---
title: Academy
url: https://platform.claude.com/docs/en/api/beta/organization/academy
---

# Academy

## Academy › Enrollments

### List Academy Enrollments

**GET** `/v1/organizations/academy/enrollments`

List the Academy Enrollments of the organization's members. Each one shows a member's progress in one Claude Academy course.

The list includes only current members' enrollments that count toward the organization. An enrollment usually counts toward the organization that the member was signed in to when they enrolled. An enrollment can leave the list without notice, such as when a member leaves the organization or deletes their Claude Academy data.

**Accepted credentials:** an Admin API key with the `read:academy` scope.

This endpoint is available to Claude Enterprise organizations only. It is not available to Claude Platform (Claude Console) organizations, or to organizations with HIPAA readiness enabled.

#### Query parameters

- `limit: optional number`

  Number of items to return per page.

  Defaults to `20`. Ranges from `1` to `1000`.

  default: 20, minimum: 1, maximum: 1000

- `order: optional "asc" or "desc"`

  Sort direction. Defaults to `desc`, newest first.

  default: desc

  - `"asc"`

  - `"desc"`

- `order_by: optional "created_at" or "updated_at"`

  Timestamp field to sort by. Defaults to `created_at`. Enrollments with the same timestamp are sorted by `id`.

  default: created_at

  - `"created_at"`

  - `"updated_at"`

- `page: optional string`

  Optionally set to the `next_page` token from the previous response.

  minLength: 1, maxLength: 1024

- `"updated_at[gt]": optional string`

  Filter by `updated_at`, as an RFC 3339 timestamp. Set `order_by=updated_at` too. You can combine [gte], [gt], [lte] and [lt]. [gte] and [gt] also return enrollments updated slightly before the timestamp.

  format: date-time

- `"updated_at[gte]": optional string`

  Filter by `updated_at`, as an RFC 3339 timestamp. Set `order_by=updated_at` too. You can combine [gte], [gt], [lte] and [lt]. [gte] and [gt] also return enrollments updated slightly before the timestamp.

  format: date-time

- `"updated_at[lt]": optional string`

  Filter by `updated_at`, as an RFC 3339 timestamp. Set `order_by=updated_at` too. You can combine [gte], [gt], [lte] and [lt]. [gte] and [gt] also return enrollments updated slightly before the timestamp.

  format: date-time

- `"updated_at[lte]": optional string`

  Filter by `updated_at`, as an RFC 3339 timestamp. Set `order_by=updated_at` too. You can combine [gte], [gt], [lte] and [lt]. [gte] and [gt] also return enrollments updated slightly before the timestamp.

  format: date-time

#### Headers

- `"anthropic-version": optional string`

  The version of the Claude API you want to use.

  Read more about versioning and our version history [here](https://platform.claude.com/docs/en/api/versioning?sdk=http).

- `"anthropic-beta": optional array of AnthropicBeta`

  Optional header to specify the beta version(s) you want to use.

  - `string`

  - `"computer-use-2024-10-22"`

  - `"computer-use-2025-01-24"`

  - `"output-128k-2025-02-19"`

  - `"mcp-client-2025-04-04"`

  - `"mcp-client-2025-11-20"`

  - `"dev-full-thinking-2025-05-14"`

  - `"interleaved-thinking-2025-05-14"`

  - `"code-execution-2025-05-22"`

  - `"context-1m-2025-08-07"`

  - `"context-management-2025-06-27"`

  - `"model-context-window-exceeded-2025-08-26"`

  - `"fast-mode-2026-02-01"`

  - `"output-300k-2026-03-24"`

  - `"user-profiles-2026-03-24"`

  - `"user-profiles-2026-08-18"`

  - `"user-profiles-2026-09-04"`

  - `"advisor-tool-2026-03-01"`

  - `"managed-agents-2026-04-01"`

  - `"dreaming-2026-04-21"`

  - `"thinking-token-count-2026-05-13"`

  - `"server-side-fallback-2026-06-01"`

  - `"server-side-fallback-2026-07-01"`

  - `"fallback-credit-2026-06-01"`

  - `"fallback-credit-2026-07-01"`

  - `"agent-memory-2026-07-22"`

  - `"mid-conversation-tool-changes-2026-07-01"`

  - `"compact-2026-01-12"`

  - `"computer-use-2025-11-24"`

  - `"mcp-tunnels-2026-06-22"`

  - `"structured-outputs-2025-11-13"`

  - `"task-budgets-2026-03-13"`

  - `"thinking-display-updates-2026-08-18"`

  - `"mid-conversation-output-config-2026-07-01"`

  - `"thinking-binding-controls-2026-08-01"`

  - `"mid-conversation-system-clear-at-2026-08-21"`

  - `"compact-2026-09-04"`

  - `"inline-tools-2026-09-15"`

  - `"mcp-client-2026-09-15"`

  - `"ce-plugins-2026-09-01"`

  - `"spend-limit-reads-2026-09-26"`

  - `"telemetry-destinations-2026-08-11"`

  - `"webhooks-2026-10-07"`

  - `"admin-user-sign-out-2026-10-08"`

  - `"message-threads-2026-08-12"`

  - `"analytics-usage-cost-2026-08-24"`

  - `"experimental-claude-tag-2026-10-21"`

  - `"admin-ip-allowlist-2026-10-22"`

  - `"ce-claude-code-managed-settings-2026-10-06"`

  - `"ce-connectors-2026-09-16"`

  - `"ce-project-tags-2026-10-09"`

  - `"efs-2026-10-01"`

  - `"google-managed-data-controls-2026-09-01"`

  - `"mcp-client-2026-11-21"`

  - `"platform-efs-attestation-2026-11-05"`

  - `"resumption-2026-10-08"`

  - `"thinking-display-titles-2026-12-01"`

  - `"user-profiles-billing-2026-10-01"`

#### Returns

- `data: array of BetaAcademyEnrollment`

  - `type: "academy_enrollment"`

    default: academy_enrollment

  - `id: string`

    Tagged ID of the enrollment (`acen_` prefix).

  - `actor: BetaAcademyEnrollmentActor`

    The member whose enrollment this is. Check `type` before reading the other fields, because other types can be added.

    - `BetaAcademyEnrollmentUserActor object`

      The member whose enrollment this is.

      - `type: "user_actor"`

        default: user_actor

      - `email_address: string or null`

        The member's email address; null if they have no verified one.

      - `user_id: string`

        Tagged ID of the user (`user_` prefix).

  - `badge_issued_at: string or null`

    RFC 3339 timestamp of when the member's badge for the course was issued; null while the member has no badge.

    format: date-time

  - `course_id: string`

    ID of the course (`acco_` prefix).

  - `course_title: string or null`

    The course's current title, in English; null when the course is no longer offered to the organization.

  - `created_at: string`

    RFC 3339 timestamp of when the member first enrolled.

    format: date-time

  - `status: BetaAcademyEnrollmentStatus`

    How far the member got. Treat a `type` that you do not recognize as not completed.

    - `BetaAcademyEnrollmentEnrolledStatus object`

      The member has enrolled.

      - `type: "enrolled"`

        default: enrolled

    - `BetaAcademyEnrollmentInProgressStatus object`

      The member has started a lesson.

      - `type: "in_progress"`

        default: in_progress

    - `BetaAcademyEnrollmentCompletedStatus object`

      The member has completed the course.

      - `type: "completed"`

        default: completed

      - `completed_at: string or null`

        RFC 3339 timestamp of when the member completed the course; null when the date is not known.

        format: date-time

    - `BetaAcademyEnrollmentWithdrawnStatus object`

      The member has withdrawn from the course.

      - `type: "withdrawn"`

        default: withdrawn

  - `updated_at: string`

    RFC 3339 timestamp of the latest of: when Claude Academy recorded the enrollment, the last change to `status` or `badge_issued_at`, and when the member moved the enrollment to this organization.

    format: date-time

- `next_page: string or null`

  Token to provide in as `page` in the subsequent request to retrieve the next page of data.

#### Example

```bash
curl https://api.anthropic.com/v1/organizations/academy/enrollments \
    -H 'anthropic-version: 2026-10-21' \
    -H "Authorization: Bearer $ANTHROPIC_API_KEY"
```

##### Response (200)

```json
{
  "data": [
    {
      "id": "acen_01HXYZABCDEFGH",
      "actor": {
        "email_address": "user@example.com",
        "type": "user_actor",
        "user_id": "user_01WxYzAbCdEfGhJkMnPqRsTu"
      },
      "badge_issued_at": "2026-12-08T18:04:10Z",
      "course_id": "acco_tk9do23ky8ac",
      "course_title": "Claude Code 101",
      "created_at": "2026-12-03T16:20:00Z",
      "status": {
        "type": "enrolled"
      },
      "type": "academy_enrollment",
      "updated_at": "2026-12-08T18:04:10Z"
    }
  ],
  "next_page": "next_page"
}
```