---
title: Acknowledge Work
url: https://platform.claude.com/docs/en/api/beta/environments/work/ack
---

# Acknowledge Work

**POST** `/v1/environments/{environment_id}/work/{work_id}/ack`

Note: these endpoints are called automatically by the pre-built environment worker provided in the SDKs and CLI, for orchestrating sessions with self-hosted sandbox environments. They are included here as a reference; you do not need to invoke them directly.

Acknowledge receipt of a work item, transitioning it from 'queued' to 'starting' and removing it from the queue.

## Path parameters

- `environment_id: string`

- `work_id: string`

## Headers

- `"anthropic-version": optional string`

  The version of the Claude API you want to use.

  Read more about versioning and our version history [here](https://platform.claude.com/docs/en/api/versioning?sdk=http).

- `"anthropic-beta": optional array of AnthropicBeta`

  Optional header to specify the beta version(s) you want to use.

  - `string`

  - `"computer-use-2024-10-22"`

  - `"computer-use-2025-01-24"`

  - `"output-128k-2025-02-19"`

  - `"mcp-client-2025-04-04"`

  - `"mcp-client-2025-11-20"`

  - `"dev-full-thinking-2025-05-14"`

  - `"interleaved-thinking-2025-05-14"`

  - `"code-execution-2025-05-22"`

  - `"context-1m-2025-08-07"`

  - `"context-management-2025-06-27"`

  - `"model-context-window-exceeded-2025-08-26"`

  - `"fast-mode-2026-02-01"`

  - `"output-300k-2026-03-24"`

  - `"user-profiles-2026-03-24"`

  - `"user-profiles-2026-08-18"`

  - `"user-profiles-2026-09-04"`

  - `"advisor-tool-2026-03-01"`

  - `"managed-agents-2026-04-01"`

  - `"dreaming-2026-04-21"`

  - `"thinking-token-count-2026-05-13"`

  - `"server-side-fallback-2026-06-01"`

  - `"server-side-fallback-2026-07-01"`

  - `"fallback-credit-2026-06-01"`

  - `"fallback-credit-2026-07-01"`

  - `"agent-memory-2026-07-22"`

  - `"mid-conversation-tool-changes-2026-07-01"`

  - `"compact-2026-01-12"`

  - `"computer-use-2025-11-24"`

  - `"mcp-tunnels-2026-06-22"`

  - `"structured-outputs-2025-11-13"`

  - `"task-budgets-2026-03-13"`

  - `"thinking-display-updates-2026-08-18"`

  - `"mid-conversation-output-config-2026-07-01"`

  - `"thinking-binding-controls-2026-08-01"`

  - `"mid-conversation-system-clear-at-2026-08-21"`

  - `"compact-2026-09-04"`

  - `"inline-tools-2026-09-15"`

  - `"mcp-client-2026-09-15"`

  - `"ce-plugins-2026-09-01"`

  - `"spend-limit-reads-2026-09-26"`

  - `"telemetry-destinations-2026-08-11"`

  - `"webhooks-2026-10-07"`

  - `"admin-user-sign-out-2026-10-08"`

  - `"message-threads-2026-08-12"`

  - `"analytics-usage-cost-2026-08-24"`

  - `"experimental-claude-tag-2026-10-21"`

  - `"admin-ip-allowlist-2026-10-22"`

  - `"ce-claude-code-managed-settings-2026-10-06"`

  - `"ce-connectors-2026-09-16"`

  - `"ce-project-tags-2026-10-09"`

  - `"efs-2026-10-01"`

  - `"google-managed-data-controls-2026-09-01"`

  - `"mcp-client-2026-11-21"`

  - `"platform-efs-attestation-2026-11-05"`

  - `"resumption-2026-10-08"`

  - `"thinking-display-titles-2026-12-01"`

  - `"user-profiles-billing-2026-10-01"`

## Returns

- `BetaSelfHostedWork object`

  Work resource representing a unit of work in a self-hosted environment.

  Work items are queued when sessions are created or when long-dormant sessions
  receive new messages. The environment worker polls for work to execute in a
  self-hosted sandbox.

  - `type: "work"`

    The type of object (always 'work')

    default: work

  - `id: string`

    Work identifier (e.g., 'work_...')

  - `acknowledged_at: string or null`

    RFC 3339 timestamp when the work item was acknowledged and assigned to a self-hosted sandbox

  - `created_at: string`

    RFC 3339 timestamp when work was created

  - `data: BetaSessionWorkData`

    The actual work to be performed

    - `type: "session"`

      Type of work data

    - `id: string`

      Session identifier (e.g., 'session_...')

  - `environment_id: string`

    Environment identifier this work belongs to (e.g., `env_...`)

  - `latest_heartbeat_at: string or null`

    RFC 3339 timestamp of the most recent heartbeat

  - `metadata: map[string]`

    User-provided metadata key-value pairs associated with this work item

  - `secret: string or null`

    Credential payload used by the environment worker to execute this work item. May be populated when polling for work; null on all other retrieval paths.

  - `started_at: string or null`

    RFC 3339 timestamp when work execution started

  - `state: "queued" or "starting" or "active" or 2 more`

    Current state of the work item

    - `"queued"`

    - `"starting"`

    - `"active"`

    - `"stopping"`

    - `"stopped"`

  - `stop_requested_at: string or null`

    RFC 3339 timestamp when stop was requested

  - `stopped_at: string or null`

    RFC 3339 timestamp when work execution stopped

## Example

```bash
curl https://api.anthropic.com/v1/environments/$ENVIRONMENT_ID/work/$WORK_ID/ack \
    -X POST \
    -H 'Content-Length: 0' \
    -H 'anthropic-version: 2026-10-21' \
    -H 'anthropic-beta: managed-agents-2026-04-01' \
    -H "Authorization: Bearer $ANTHROPIC_API_KEY"
```

### Response (200)

```json
{
  "id": "id",
  "acknowledged_at": "acknowledged_at",
  "created_at": "created_at",
  "data": {
    "id": "id",
    "type": "session"
  },
  "environment_id": "environment_id",
  "latest_heartbeat_at": "latest_heartbeat_at",
  "metadata": {
    "foo": "string"
  },
  "secret": "secret",
  "started_at": "started_at",
  "state": "queued",
  "stop_requested_at": "stop_requested_at",
  "stopped_at": "stopped_at",
  "type": "work"
}
```

## Example (Claude Platform on AWS)

```bash
curl https://aws-external-anthropic.$AWS_REGION.api.aws/v1/environments/$ENVIRONMENT_ID/work/$WORK_ID/ack \
    -X POST \
    -H 'anthropic-version: 2026-10-21' \
    -H 'anthropic-beta: managed-agents-2026-04-01' \
    --aws-sigv4 "aws:amz:$AWS_REGION:aws-external-anthropic" \
    --user "$AWS_ACCESS_KEY_ID:$AWS_SECRET_ACCESS_KEY" \
    -H "x-amz-security-token: $AWS_SESSION_TOKEN" \
    -H "anthropic-workspace-id: $ANTHROPIC_AWS_WORKSPACE_ID"
```

## Example (Google Cloud, Anthropic managed)

```bash
curl https://claude.googleapis.com/v1/projects/$ANTHROPIC_GOOGLE_CLOUD_PROJECT/locations/global/workspaces/$ANTHROPIC_GOOGLE_CLOUD_WORKSPACE_ID/invoke/v1/environments/$ENVIRONMENT_ID/work/$WORK_ID/ack \
    -X POST \
    -H 'Content-Length: 0' \
    -H 'anthropic-version: 2026-10-21' \
    -H 'anthropic-beta: managed-agents-2026-04-01' \
    -H "Authorization: Bearer $(gcloud auth application-default print-access-token)"
```