---
title: Action URLs
url: https://platform.claude.com/docs/en/api/beta/user_profiles/action_urls
---

# Action URLs

## Create Action URL

**POST** `/v1/user_profiles/{user_profile_id}/action_urls`

Create a link that sends the profile's end customer to the Verification Portal.

See [Send an end customer a link to the Verification Portal](https://platform.claude.com/docs/en/manage-claude/user-profiles-verification-portal?sdk=http) for when to create the link and what the end customer sees.

### Path parameters

- `user_profile_id: string`

  The ID of the user profile the action is for (`uprof_...`).

### Headers

- `"anthropic-version": optional string`

  The version of the Claude API you want to use.

  Read more about versioning and our version history [here](https://platform.claude.com/docs/en/api/versioning?sdk=http).

- `"anthropic-beta": optional array of AnthropicBeta`

  Optional header to specify the beta version(s) you want to use.

  - `string`

  - `"computer-use-2024-10-22"`

  - `"computer-use-2025-01-24"`

  - `"output-128k-2025-02-19"`

  - `"mcp-client-2025-04-04"`

  - `"mcp-client-2025-11-20"`

  - `"dev-full-thinking-2025-05-14"`

  - `"interleaved-thinking-2025-05-14"`

  - `"code-execution-2025-05-22"`

  - `"context-1m-2025-08-07"`

  - `"context-management-2025-06-27"`

  - `"model-context-window-exceeded-2025-08-26"`

  - `"fast-mode-2026-02-01"`

  - `"output-300k-2026-03-24"`

  - `"user-profiles-2026-03-24"`

  - `"user-profiles-2026-08-18"`

  - `"user-profiles-2026-09-04"`

  - `"advisor-tool-2026-03-01"`

  - `"managed-agents-2026-04-01"`

  - `"dreaming-2026-04-21"`

  - `"thinking-token-count-2026-05-13"`

  - `"server-side-fallback-2026-06-01"`

  - `"server-side-fallback-2026-07-01"`

  - `"fallback-credit-2026-06-01"`

  - `"fallback-credit-2026-07-01"`

  - `"agent-memory-2026-07-22"`

  - `"mid-conversation-tool-changes-2026-07-01"`

  - `"compact-2026-01-12"`

  - `"computer-use-2025-11-24"`

  - `"mcp-tunnels-2026-06-22"`

  - `"structured-outputs-2025-11-13"`

  - `"task-budgets-2026-03-13"`

  - `"thinking-display-updates-2026-08-18"`

  - `"mid-conversation-output-config-2026-07-01"`

  - `"thinking-binding-controls-2026-08-01"`

  - `"mid-conversation-system-clear-at-2026-08-21"`

  - `"compact-2026-09-04"`

  - `"inline-tools-2026-09-15"`

  - `"mcp-client-2026-09-15"`

  - `"ce-plugins-2026-09-01"`

  - `"spend-limit-reads-2026-09-26"`

  - `"telemetry-destinations-2026-08-11"`

  - `"webhooks-2026-10-07"`

  - `"admin-user-sign-out-2026-10-08"`

  - `"message-threads-2026-08-12"`

  - `"analytics-usage-cost-2026-08-24"`

  - `"experimental-claude-tag-2026-10-21"`

  - `"admin-ip-allowlist-2026-10-22"`

  - `"ce-claude-code-managed-settings-2026-10-06"`

  - `"ce-connectors-2026-09-16"`

  - `"ce-project-tags-2026-10-09"`

  - `"efs-2026-10-01"`

  - `"google-managed-data-controls-2026-09-01"`

  - `"mcp-client-2026-11-21"`

  - `"platform-efs-attestation-2026-11-05"`

  - `"resumption-2026-10-08"`

  - `"thinking-display-titles-2026-12-01"`

  - `"user-profiles-billing-2026-10-01"`

- `"anthropic-workspace-id": optional string`

  Optional header to select the Workspace for this request. The value is a Workspace ID (for example, `wrkspc_011CZkZaBF1tNoB5wlCeusgy`).

  Only needed for credentials that can act on more than one Workspace. A credential that belongs to a specific Workspace may omit it; if sent, it must match that Workspace.

### Body parameters

- `action: BetaUserProfileAction`

  The action that the person who opens the URL takes.

  - `BetaUserProfileEnrollEndUserAction object`

    The end-user that the profile represents enrolls in a program.

    - `type: "enroll_end_user"`

### Returns

- `BetaUserProfileActionURL object`

  A URL to give to the person who takes the requested action.

  - `type: "user_profile_action_url"`

    Object type. Always `user_profile_action_url`.

  - `expires_at: string`

    When the URL stops working, in RFC 3339 format.

    format: date-time

  - `url: string`

    The URL to give to the person who takes the action. Anyone who holds it can open it until `expires_at`.

### Example

```bash
curl https://api.anthropic.com/v1/user_profiles/$USER_PROFILE_ID/action_urls \
    -H 'Content-Type: application/json' \
    -H 'anthropic-version: 2026-10-21' \
    -H "Authorization: Bearer $ANTHROPIC_API_KEY" \
    -d '{
          "action": {
            "type": "enroll_end_user"
          }
        }'
```

#### Response (200)

```json
{
  "expires_at": "2026-03-15T10:15:00Z",
  "type": "user_profile_action_url",
  "url": "https://platform.claude.com/user-profiles/enrollment/M3J0bGJxZ2ppMnptbnB1"
}
```

### Example (Google Cloud, Anthropic managed)

```bash
curl https://claude.googleapis.com/v1/projects/$ANTHROPIC_GOOGLE_CLOUD_PROJECT/locations/global/claudeOrganization/invoke/v1/user_profiles/$USER_PROFILE_ID/action_urls \
    -H 'Content-Type: application/json' \
    -H 'anthropic-version: 2026-10-21' \
    -H "Authorization: Bearer $(gcloud auth application-default print-access-token)" \
    -d '{
          "action": {
            "type": "enroll_end_user"
          }
        }'
```

## Domain types

### Beta User Profile Action

- `BetaUserProfileAction = BetaUserProfileEnrollEndUserAction`

  The action that the person who opens the URL takes, discriminated by `type`.

  - `BetaUserProfileEnrollEndUserAction object`

    The end-user that the profile represents enrolls in a program.

    - `type: "enroll_end_user"`

### Beta User Profile Action URL

- `BetaUserProfileActionURL object`

  A URL to give to the person who takes the requested action.

  - `type: "user_profile_action_url"`

    Object type. Always `user_profile_action_url`.

  - `expires_at: string`

    When the URL stops working, in RFC 3339 format.

    format: date-time

  - `url: string`

    The URL to give to the person who takes the action. Anyone who holds it can open it until `expires_at`.

### Beta User Profile Enroll End User Action

- `BetaUserProfileEnrollEndUserAction object`

  The end-user that the profile represents enrolls in a program.

  - `type: "enroll_end_user"`