---
title: Activate External Storage
url: https://platform.claude.com/docs/en/api/beta/organization/external_storage/activate
---

# Activate External Storage

**POST** `/v1/organizations/external_storage/{external_storage_id}/activate`

Verify pending External Storage and make it available. Storage that is
already available, active or draining comes back unchanged, without any
check.

## Path parameters

- `external_storage_id: string`

  The External Storage ID, which starts with `estrg_`. Through Claude Platform on AWS, storage whose `provider_config.type` is `aws` has its bucket ARN as its ID instead: `arn:<partition>:s3:::<bucket_name>`, where `<partition>` is the partition of the bucket's region.

## Headers

- `"anthropic-version": optional string`

  The version of the Claude API you want to use.

  Read more about versioning and our version history [here](https://platform.claude.com/docs/en/api/versioning?sdk=http).

- `"anthropic-beta": array of AnthropicBeta`

  This endpoint is in beta: requests must send `efs-2026-10-01` in this header.

  - `string`

  - `"computer-use-2024-10-22"`

  - `"computer-use-2025-01-24"`

  - `"output-128k-2025-02-19"`

  - `"mcp-client-2025-04-04"`

  - `"mcp-client-2025-11-20"`

  - `"dev-full-thinking-2025-05-14"`

  - `"interleaved-thinking-2025-05-14"`

  - `"code-execution-2025-05-22"`

  - `"context-1m-2025-08-07"`

  - `"context-management-2025-06-27"`

  - `"model-context-window-exceeded-2025-08-26"`

  - `"fast-mode-2026-02-01"`

  - `"output-300k-2026-03-24"`

  - `"user-profiles-2026-03-24"`

  - `"user-profiles-2026-08-18"`

  - `"user-profiles-2026-09-04"`

  - `"advisor-tool-2026-03-01"`

  - `"managed-agents-2026-04-01"`

  - `"dreaming-2026-04-21"`

  - `"thinking-token-count-2026-05-13"`

  - `"server-side-fallback-2026-06-01"`

  - `"server-side-fallback-2026-07-01"`

  - `"fallback-credit-2026-06-01"`

  - `"fallback-credit-2026-07-01"`

  - `"agent-memory-2026-07-22"`

  - `"mid-conversation-tool-changes-2026-07-01"`

  - `"compact-2026-01-12"`

  - `"computer-use-2025-11-24"`

  - `"mcp-tunnels-2026-06-22"`

  - `"structured-outputs-2025-11-13"`

  - `"task-budgets-2026-03-13"`

  - `"thinking-display-updates-2026-08-18"`

  - `"mid-conversation-output-config-2026-07-01"`

  - `"thinking-binding-controls-2026-08-01"`

  - `"mid-conversation-system-clear-at-2026-08-21"`

  - `"compact-2026-09-04"`

  - `"inline-tools-2026-09-15"`

  - `"mcp-client-2026-09-15"`

  - `"ce-plugins-2026-09-01"`

  - `"spend-limit-reads-2026-09-26"`

  - `"telemetry-destinations-2026-08-11"`

  - `"webhooks-2026-10-07"`

  - `"admin-user-sign-out-2026-10-08"`

  - `"message-threads-2026-08-12"`

  - `"analytics-usage-cost-2026-08-24"`

  - `"experimental-claude-tag-2026-10-21"`

  - `"admin-ip-allowlist-2026-10-22"`

  - `"ce-claude-code-managed-settings-2026-10-06"`

  - `"ce-connectors-2026-09-16"`

  - `"ce-project-tags-2026-10-09"`

  - `"efs-2026-10-01"`

  - `"google-managed-data-controls-2026-09-01"`

  - `"mcp-client-2026-11-21"`

  - `"platform-efs-attestation-2026-11-05"`

  - `"resumption-2026-10-08"`

  - `"thinking-display-titles-2026-12-01"`

  - `"user-profiles-billing-2026-10-01"`

## Returns

- `BetaExternalStorage object`

  A storage bucket in the organization's own cloud account. Anthropic writes
  inference data to it from each Workspace it is attached to.

  - `type: "external_storage"`

    default: external_storage

  - `id: string`

    The External Storage ID, which starts with `estrg_`. Through Claude Platform on AWS, storage whose `provider_config.type` is `aws` has its bucket ARN as its ID instead: `arn:<partition>:s3:::<bucket_name>`, where `<partition>` is the partition of the bucket's region.

  - `created_at: string`

    format: date-time

  - `display_name: string or null`

    Human-friendly display name. Null if none was set.

  - `provider_config: BetaAWSExternalStorageConfig or BetaGCPExternalStorageConfig`

    - `BetaAWSExternalStorageConfig object`

      An Amazon S3 bucket.

      - `type: "aws"`

        default: aws

      - `account_id: string`

        12-digit ID of the AWS account that owns the bucket.

      - `bucket_name: string`

        The bucket's name, without `s3://`.

      - `region: string`

        The bucket's AWS region.

    - `BetaGCPExternalStorageConfig object`

      A Google Cloud Storage bucket.

      - `type: "gcp"`

        default: gcp

      - `bucket_name: string`

        The bucket's name, without `gs://`.

      - `project_number: string`

        Number of the Google Cloud project that holds the bucket.

      - `region: string`

        The bucket's Google Cloud region.

  - `setup_template_version: string or null`

    The version of Anthropic's setup template whose IAM role names this storage was found to use at activation. Null if no version was recorded, as for storage not yet activated or not on S3.

  - `status: BetaPendingConfigurationExternalStorageStatus or BetaAvailableExternalStorageStatus or BetaActiveExternalStorageStatus or BetaDrainingExternalStorageStatus`

    - `BetaPendingConfigurationExternalStorageStatus object`

      The storage isn't verified yet.

      - `type: "pending_configuration"`

        default: pending_configuration

    - `BetaAvailableExternalStorageStatus object`

      The storage is verified, no Workspace has it attached, and Anthropic doesn't use
      the bucket.

      - `type: "available"`

        default: available

      - `healthy: boolean`

        Whether the bucket passed its latest recorded check. It can stay `true` after the bucket stops working, so don't use it for monitoring.

      - `last_checked_at: string`

        When the bucket's latest recorded check ran, in RFC 3339.

        format: date-time

    - `BetaActiveExternalStorageStatus object`

      At least one Workspace has the storage attached.

      - `type: "active"`

        default: active

      - `healthy: boolean`

        Whether the bucket passed its latest recorded check. It can stay `true` after the bucket stops working, so don't use it for monitoring.

      - `last_checked_at: string`

        When the bucket's latest recorded check ran, in RFC 3339.

        format: date-time

    - `BetaDrainingExternalStorageStatus object`

      No Workspace has the storage attached. A Workspace can attach it again, unless
      `removal_started` is true.

      - `type: "draining"`

        default: draining

      - `healthy: boolean`

        Whether the bucket passed its latest recorded check. It can stay `true` after the bucket stops working, so don't use it for monitoring.

      - `last_checked_at: string`

        When the bucket's latest recorded check ran, in RFC 3339.

        format: date-time

      - `removal_started: boolean`

        True once a delete has started removing this storage, which can't be undone. It then can't be attached, and another delete finishes the removal.

        default: false

  - `updated_at: string`

    format: date-time

  - `user_profile_id: string or null`

    The user profile the storage is bound to, or null.

## Errors

Any method can also return the general [HTTP errors](https://platform.claude.com/docs/en/api/errors?sdk=http).

Each code below is the value of `error.details.error_code` in the response body.

- `grant_required` (HTTP status 400)

  Anthropic has not approved External Storage for the organization, for the Workspace or, for storage bound to a user profile, for that user profile. Contact your Anthropic account team.

- `invalid_storage_arn` (HTTP status 400)

  On Claude Platform on AWS, the External Storage ID in the request is neither a bucket ARN nor an `estrg_` ID, or is the `estrg_` ID of AWS storage. Name AWS storage by its bucket ARN, `arn:<partition>:s3:::<bucket_name>`, which responses return as its `id`.

- `organization_not_eligible` (HTTP status 400)

  The feature isn't offered to this organization. The error's `message` names the kind of organization or, when it names none, says to contact your Anthropic account team.

- `provider_not_allowed` (HTTP status 400)

  The request can't use External Storage on this cloud provider. The error's message says why.

- `storage_verification_failed` (HTTP status 400)

  The External Storage failed verification, so the request changed nothing. `failed_checks` lists what to fix.

- `user_profile_not_found` (HTTP status 400)

  The request depends on a user profile that does not exist in the organization or is no longer active. The request either names this user profile by ID, or names a resource, such as an External Key, that is bound to it.

- `sandbox_egress_restricted` (HTTP status 403)

  The request came from a Claude sandbox with restricted network access, which is not allowed to make this request. Send it from outside the sandbox, or from a sandbox with unrestricted network access.

- `authorization_check_unavailable` (HTTP status 503)

  One of the organization's approvals from Anthropic could not be read right now, so nothing was done. Retry, after the `Retry-After` delay if the response gives one.

## Example

```bash
curl https://api.anthropic.com/v1/organizations/external_storage/$EXTERNAL_STORAGE_ID/activate \
    -X POST \
    -H 'Content-Length: 0' \
    -H 'anthropic-version: 2026-10-21' \
    -H 'anthropic-beta: efs-2026-10-01' \
    -H "Authorization: Bearer $ANTHROPIC_API_KEY"
```

### Response (200)

```json
{
  "id": "estrg_01SDCCSbTxrXDpWc1phhtcfK",
  "created_at": "2024-10-30T23:58:27.427722Z",
  "display_name": "display_name",
  "provider_config": {
    "account_id": "111122223333",
    "bucket_name": "acme-safety-retention",
    "region": "us-east-1",
    "type": "aws"
  },
  "setup_template_version": "2",
  "status": {
    "type": "pending_configuration"
  },
  "type": "external_storage",
  "updated_at": "2024-10-30T23:58:27.427722Z",
  "user_profile_id": "uprof_01SDCCSbTxrXDpWc1phhtcfK"
}
```

## Example (Claude Platform on AWS)

```bash
curl https://aws-external-anthropic.$AWS_REGION.api.aws/v1/organizations/external_storage/$EXTERNAL_STORAGE_ID/activate \
    -X POST \
    -H 'anthropic-version: 2026-10-21' \
    -H 'anthropic-beta: efs-2026-10-01' \
    --aws-sigv4 "aws:amz:$AWS_REGION:aws-external-anthropic" \
    --user "$AWS_ACCESS_KEY_ID:$AWS_SECRET_ACCESS_KEY" \
    -H "x-amz-security-token: $AWS_SESSION_TOKEN" \
    -H "anthropic-workspace-id: $ANTHROPIC_AWS_WORKSPACE_ID"
```