---
title: Add a Telemetry Destination Workspace
url: https://platform.claude.com/docs/en/api/beta/organization/telemetry_destinations/workspaces/add
---

# Add a Telemetry Destination Workspace

**POST** `/v1/organizations/telemetry_destinations/{destination_id}/workspaces/{workspace_id}`

Add one workspace to a destination's workspace list.

Under `include` the workspace's spans start going to the destination. Under `exclude` they stop. A list holds at most 1,000 workspaces.

Adding a workspace that is already on the list changes nothing and returns the existing entry. An archived workspace that isn't on the list yet can't be added. A destination whose `workspaces.type` is `all` doesn't have a list, so the API returns 400. To change which workspaces such a destination covers, update its `workspaces`.

See the [OpenTelemetry export guide](https://platform.claude.com/docs/en/manage-claude/opentelemetry/api?sdk=http#choose-workspaces-for-a-destination) to learn more about choosing the workspaces of a destination.

## Path parameters

- `destination_id: string`

  ID of the destination (`tdst_...`).

- `workspace_id: string`

  ID of the workspace to add (`wrkspc_...`).

## Headers

- `"anthropic-version": optional string`

  The version of the Claude API you want to use.

  Read more about versioning and our version history [here](https://platform.claude.com/docs/en/api/versioning?sdk=http).

- `"anthropic-beta": optional array of AnthropicBeta`

  Optional header to specify the beta version(s) you want to use.

  - `string`

  - `"computer-use-2024-10-22"`

  - `"computer-use-2025-01-24"`

  - `"output-128k-2025-02-19"`

  - `"mcp-client-2025-04-04"`

  - `"mcp-client-2025-11-20"`

  - `"dev-full-thinking-2025-05-14"`

  - `"interleaved-thinking-2025-05-14"`

  - `"code-execution-2025-05-22"`

  - `"context-1m-2025-08-07"`

  - `"context-management-2025-06-27"`

  - `"model-context-window-exceeded-2025-08-26"`

  - `"fast-mode-2026-02-01"`

  - `"output-300k-2026-03-24"`

  - `"user-profiles-2026-03-24"`

  - `"user-profiles-2026-08-18"`

  - `"user-profiles-2026-09-04"`

  - `"advisor-tool-2026-03-01"`

  - `"managed-agents-2026-04-01"`

  - `"dreaming-2026-04-21"`

  - `"thinking-token-count-2026-05-13"`

  - `"server-side-fallback-2026-06-01"`

  - `"server-side-fallback-2026-07-01"`

  - `"fallback-credit-2026-06-01"`

  - `"fallback-credit-2026-07-01"`

  - `"agent-memory-2026-07-22"`

  - `"mid-conversation-tool-changes-2026-07-01"`

  - `"compact-2026-01-12"`

  - `"computer-use-2025-11-24"`

  - `"mcp-tunnels-2026-06-22"`

  - `"structured-outputs-2025-11-13"`

  - `"task-budgets-2026-03-13"`

  - `"thinking-display-updates-2026-08-18"`

  - `"mid-conversation-output-config-2026-07-01"`

  - `"thinking-binding-controls-2026-08-01"`

  - `"mid-conversation-system-clear-at-2026-08-21"`

  - `"compact-2026-09-04"`

  - `"inline-tools-2026-09-15"`

  - `"mcp-client-2026-09-15"`

  - `"ce-plugins-2026-09-01"`

  - `"spend-limit-reads-2026-09-26"`

  - `"telemetry-destinations-2026-08-11"`

  - `"webhooks-2026-10-07"`

  - `"admin-user-sign-out-2026-10-08"`

  - `"message-threads-2026-08-12"`

  - `"analytics-usage-cost-2026-08-24"`

  - `"experimental-claude-tag-2026-10-21"`

  - `"admin-ip-allowlist-2026-10-22"`

  - `"ce-claude-code-managed-settings-2026-10-06"`

  - `"ce-connectors-2026-09-16"`

  - `"ce-project-tags-2026-10-09"`

  - `"efs-2026-10-01"`

  - `"google-managed-data-controls-2026-09-01"`

  - `"mcp-client-2026-11-21"`

  - `"platform-efs-attestation-2026-11-05"`

  - `"resumption-2026-10-08"`

  - `"thinking-display-titles-2026-12-01"`

  - `"user-profiles-billing-2026-10-01"`

## Returns

- `BetaTelemetryDestinationWorkspace object`

  A workspace on a telemetry destination's workspace list.

  Under `include`, the destination covers the workspace. Under `exclude`, the destination covers every workspace except this one. The entry doesn't have an `id`. Its `telemetry_destination_id` and `workspace_id` together identify it.

  - `type: "telemetry_destination_workspace"`

  - `created_at: string`

    Time the workspace was added to the list.

    format: date-time

  - `telemetry_destination_id: string`

    ID of the telemetry destination (`tdst_...`).

  - `workspace_id: string`

    ID of the workspace (`wrkspc_...`).

## Example

```bash
curl https://api.anthropic.com/v1/organizations/telemetry_destinations/$DESTINATION_ID/workspaces/$WORKSPACE_ID \
    -X POST \
    -H 'Content-Length: 0' \
    -H 'anthropic-version: 2026-10-21' \
    -H "Authorization: Bearer $ANTHROPIC_API_KEY"
```

### Response (200)

```json
{
  "created_at": "2019-12-27T18:11:19.117Z",
  "telemetry_destination_id": "telemetry_destination_id",
  "type": "telemetry_destination_workspace",
  "workspace_id": "workspace_id"
}
```

## Example (Claude Platform on AWS)

```bash
curl https://aws-external-anthropic.$AWS_REGION.api.aws/v1/organizations/telemetry_destinations/$DESTINATION_ID/workspaces/$WORKSPACE_ID \
    -X POST \
    -H 'anthropic-version: 2026-10-21' \
    --aws-sigv4 "aws:amz:$AWS_REGION:aws-external-anthropic" \
    --user "$AWS_ACCESS_KEY_ID:$AWS_SECRET_ACCESS_KEY" \
    -H "x-amz-security-token: $AWS_SESSION_TOKEN" \
    -H "anthropic-workspace-id: $ANTHROPIC_AWS_WORKSPACE_ID"
```

## Example (Google Cloud, Anthropic managed)

```bash
curl https://claude.googleapis.com/v1/projects/$ANTHROPIC_GOOGLE_CLOUD_PROJECT/locations/global/claudeOrganization/invoke/v1/organizations/telemetry_destinations/$DESTINATION_ID/workspaces/$WORKSPACE_ID \
    -X POST \
    -H 'Content-Length: 0' \
    -H 'anthropic-version: 2026-10-21' \
    -H "Authorization: Bearer $(gcloud auth application-default print-access-token)"
```