---
title: Add Federation Rule Workspace
url: https://platform.claude.com/docs/en/api/beta/organization/federation/rules/workspaces/add
---

# Add Federation Rule Workspace

**POST** `/v1/organizations/federation_rules/{federation_rule_id}/workspaces`

**Requires an OAuth access token with the `org:admin` scope**, from `ant auth login --scope org:admin` or a workload identity federation rule; Admin API keys are not accepted. See [Manage WIF with the Admin API](https://platform.claude.com/docs/en/manage-claude/wif-admin-api?sdk=http).

Enable a federation rule for a workspace.

Idempotent; re-enabling returns the existing enablement. The rule and
workspace must both belong to your organization. Membership of the
rule's target service account in this workspace is not checked at
enablement: token exchange into this workspace is rejected unless the
target is a member (it is implicitly a member of the default workspace).
Archived rules are rejected with 400. With an OAuth token, you can
manage rules whose `oauth_scope` is `workspace:developer` or
`workspace:inference`. For other scopes, you may need a Console session. See
[Permissions and
constraints](https://platform.claude.com/docs/en/manage-claude/wif-admin-api?sdk=http#permissions-and-constraints).

## Path parameters

- `federation_rule_id: string`

  ID of the federation rule.

## Headers

- `"anthropic-version": optional string`

  The version of the Claude API you want to use.

  Read more about versioning and our version history [here](https://platform.claude.com/docs/en/api/versioning?sdk=http).

- `"anthropic-beta": optional array of AnthropicBeta`

  Optional header to specify the beta version(s) you want to use.

  - `string`

  - `"computer-use-2024-10-22"`

  - `"computer-use-2025-01-24"`

  - `"output-128k-2025-02-19"`

  - `"mcp-client-2025-04-04"`

  - `"mcp-client-2025-11-20"`

  - `"dev-full-thinking-2025-05-14"`

  - `"interleaved-thinking-2025-05-14"`

  - `"code-execution-2025-05-22"`

  - `"context-1m-2025-08-07"`

  - `"context-management-2025-06-27"`

  - `"model-context-window-exceeded-2025-08-26"`

  - `"fast-mode-2026-02-01"`

  - `"output-300k-2026-03-24"`

  - `"user-profiles-2026-03-24"`

  - `"user-profiles-2026-08-18"`

  - `"user-profiles-2026-09-04"`

  - `"advisor-tool-2026-03-01"`

  - `"managed-agents-2026-04-01"`

  - `"dreaming-2026-04-21"`

  - `"thinking-token-count-2026-05-13"`

  - `"server-side-fallback-2026-06-01"`

  - `"server-side-fallback-2026-07-01"`

  - `"fallback-credit-2026-06-01"`

  - `"fallback-credit-2026-07-01"`

  - `"agent-memory-2026-07-22"`

  - `"mid-conversation-tool-changes-2026-07-01"`

  - `"compact-2026-01-12"`

  - `"computer-use-2025-11-24"`

  - `"mcp-tunnels-2026-06-22"`

  - `"structured-outputs-2025-11-13"`

  - `"task-budgets-2026-03-13"`

  - `"thinking-display-updates-2026-08-18"`

  - `"mid-conversation-output-config-2026-07-01"`

  - `"thinking-binding-controls-2026-08-01"`

  - `"mid-conversation-system-clear-at-2026-08-21"`

  - `"compact-2026-09-04"`

  - `"inline-tools-2026-09-15"`

  - `"mcp-client-2026-09-15"`

  - `"ce-plugins-2026-09-01"`

  - `"spend-limit-reads-2026-09-26"`

  - `"telemetry-destinations-2026-08-11"`

  - `"webhooks-2026-10-07"`

  - `"admin-user-sign-out-2026-10-08"`

  - `"message-threads-2026-08-12"`

  - `"analytics-usage-cost-2026-08-24"`

  - `"experimental-claude-tag-2026-10-21"`

  - `"admin-ip-allowlist-2026-10-22"`

  - `"ce-claude-code-managed-settings-2026-10-06"`

  - `"ce-connectors-2026-09-16"`

  - `"ce-project-tags-2026-10-09"`

  - `"efs-2026-10-01"`

  - `"google-managed-data-controls-2026-09-01"`

  - `"mcp-client-2026-11-21"`

  - `"platform-efs-attestation-2026-11-05"`

  - `"resumption-2026-10-08"`

  - `"thinking-display-titles-2026-12-01"`

  - `"user-profiles-billing-2026-10-01"`

## Body parameters

- `workspace_id: string`

  Tagged ID of the workspace to enable this rule for.

## Returns

- `BetaFederationRuleWorkspace object`

  - `type: "federation_rule_workspace"`

    default: federation_rule_workspace

  - `created_at: string`

    When this workspace was enabled for the rule.

    format: date-time

  - `created_by_actor_id: string or null`

    Tagged ID (`user_...` or `svac_...`) of the actor that enabled this workspace for the rule, if known.

  - `federation_rule_id: string`

    Tagged ID of the federation rule.

  - `workspace_id: string`

    Tagged ID of the workspace this rule is enabled for.

  - `workspace_name: string or null`

    Workspace display name. Populated when listing; null in the enable response.

## Errors

Any method can also return the general [HTTP errors](https://platform.claude.com/docs/en/api/errors?sdk=http).

Each code below is the value of `error.details.error_code` in the response body.

- `sandbox_egress_restricted` (HTTP status 403)

  The request came from a Claude sandbox with restricted network access, which is not allowed to make this request. Send it from outside the sandbox, or from a sandbox with unrestricted network access.

## Example

```bash
curl https://api.anthropic.com/v1/organizations/federation_rules/$FEDERATION_RULE_ID/workspaces \
    -H 'Content-Type: application/json' \
    -H 'anthropic-version: 2026-10-21' \
    -H "Authorization: Bearer $ANTHROPIC_API_KEY" \
    -d '{
          "workspace_id": "wrkspc_01AbCdEfGhJkLmNpQrStUvWx"
        }'
```

### Response (200)

```json
{
  "created_at": "2024-10-30T23:58:27.427722Z",
  "created_by_actor_id": "created_by_actor_id",
  "federation_rule_id": "federation_rule_id",
  "type": "federation_rule_workspace",
  "workspace_id": "workspace_id",
  "workspace_name": "workspace_name"
}
```