---
title: Add Project Tag Value
url: https://platform.claude.com/docs/en/api/beta/organization/apps/project_tag_keys/values/create
---

# Add Project Tag Value

**POST** `/v1/organizations/apps/project_tag_keys/{project_tag_key_id}/values`

Add a value to a tag key's list. A value that's already on the list is returned unchanged. If it's archived, it stays archived, so check `archived_at` in the response.

If the key's `allow_any_value` is `true`, the request returns a `400` with error code `tag_key_not_list`. If the key is archived, it returns a `400` with error code `tag_key_archived`.

**Accepted credentials:** an organization-level Admin API key with the `write:project_tags` scope.

Every request must include the beta header `anthropic-beta: ce-project-tags-2026-10-09`. The SDKs and the `ant` CLI send it for you. A request without it, or from an organization that doesn't have access to project tags, returns `404`. The Admin API for project tags is in beta for eligible Claude Enterprise organizations. See [Before you begin](https://platform.claude.com/docs/en/manage-claude/project-tags?sdk=http#before-you-begin).

A write that returns `503` may have applied. Retrying it is safe.

## Path parameters

- `project_tag_key_id: string`

  ID of the tag key (prefixed `tkey_`).

## Headers

- `"anthropic-version": optional string`

  The version of the Claude API you want to use.

  Read more about versioning and our version history [here](https://platform.claude.com/docs/en/api/versioning?sdk=http).

- `"anthropic-beta": array of AnthropicBeta`

  This endpoint is in beta: requests must send `ce-project-tags-2026-10-09` in this header.

  - `string`

  - `"computer-use-2024-10-22"`

  - `"computer-use-2025-01-24"`

  - `"output-128k-2025-02-19"`

  - `"mcp-client-2025-04-04"`

  - `"mcp-client-2025-11-20"`

  - `"dev-full-thinking-2025-05-14"`

  - `"interleaved-thinking-2025-05-14"`

  - `"code-execution-2025-05-22"`

  - `"context-1m-2025-08-07"`

  - `"context-management-2025-06-27"`

  - `"model-context-window-exceeded-2025-08-26"`

  - `"fast-mode-2026-02-01"`

  - `"output-300k-2026-03-24"`

  - `"user-profiles-2026-03-24"`

  - `"user-profiles-2026-08-18"`

  - `"user-profiles-2026-09-04"`

  - `"advisor-tool-2026-03-01"`

  - `"managed-agents-2026-04-01"`

  - `"dreaming-2026-04-21"`

  - `"thinking-token-count-2026-05-13"`

  - `"server-side-fallback-2026-06-01"`

  - `"server-side-fallback-2026-07-01"`

  - `"fallback-credit-2026-06-01"`

  - `"fallback-credit-2026-07-01"`

  - `"agent-memory-2026-07-22"`

  - `"mid-conversation-tool-changes-2026-07-01"`

  - `"compact-2026-01-12"`

  - `"computer-use-2025-11-24"`

  - `"mcp-tunnels-2026-06-22"`

  - `"structured-outputs-2025-11-13"`

  - `"task-budgets-2026-03-13"`

  - `"thinking-display-updates-2026-08-18"`

  - `"mid-conversation-output-config-2026-07-01"`

  - `"thinking-binding-controls-2026-08-01"`

  - `"mid-conversation-system-clear-at-2026-08-21"`

  - `"compact-2026-09-04"`

  - `"inline-tools-2026-09-15"`

  - `"mcp-client-2026-09-15"`

  - `"ce-plugins-2026-09-01"`

  - `"spend-limit-reads-2026-09-26"`

  - `"telemetry-destinations-2026-08-11"`

  - `"webhooks-2026-10-07"`

  - `"admin-user-sign-out-2026-10-08"`

  - `"message-threads-2026-08-12"`

  - `"analytics-usage-cost-2026-08-24"`

  - `"experimental-claude-tag-2026-10-21"`

  - `"admin-ip-allowlist-2026-10-22"`

  - `"ce-claude-code-managed-settings-2026-10-06"`

  - `"ce-connectors-2026-09-16"`

  - `"ce-project-tags-2026-10-09"`

  - `"efs-2026-10-01"`

  - `"google-managed-data-controls-2026-09-01"`

  - `"mcp-client-2026-11-21"`

  - `"platform-efs-attestation-2026-11-05"`

  - `"resumption-2026-10-08"`

  - `"thinking-display-titles-2026-12-01"`

  - `"user-profiles-billing-2026-10-01"`

## Body parameters

- `value: string`

  The value to add, 1 to 256 characters. A value that's already on the list, compared exactly and case-sensitively, is returned unchanged. If it's archived, it stays archived, so check `archived_at` in the response.

  minLength: 1, maxLength: 256

## Returns

- `BetaProjectTagValue object`

  One of a tag key's listed values.

  - `type: "project_tag_value"`

    Object type. Always `project_tag_value`.

    default: project_tag_value

  - `archived_at: string or null`

    RFC 3339 datetime at which the value was archived, or `null` while it is active.

    format: date-time

  - `created_at: string`

    RFC 3339 datetime at which the tag key first had this value, whether it was added to the list or set on a project.

    format: date-time

  - `project_tag_key_id: string`

    ID of the tag key the value belongs to (prefixed `tkey_`).

  - `value: string`

    The value's text. Unique within its tag key and matched exactly, including letter case.

## Errors

Any method can also return the general [HTTP errors](https://platform.claude.com/docs/en/api/errors?sdk=http).

Each code below is the value of `error.details.error_code` in the response body.

- `cmek_key_disabled` (HTTP status 400)

  The workspace's customer-managed encryption key is disabled or revoked. Re-enable the key, then retry.

- `invalid_tag_value` (HTTP status 400)

  A tag value is not a string of 1 to 256 characters with no leading or trailing whitespace, no `anthropic:` prefix in any letter case, and no control, line-break, invisible or blank-looking characters. A project's tags also take `null`, which removes a key's value.

- `tag_key_archived` (HTTP status 400)

  The tag key is archived. Values cannot be added to it, and a project's value for it can only be removed or sent back unchanged.

- `tag_key_not_list` (HTTP status 400)

  The tag key accepts any value, so this API does not list its values or add values to it. An owner can switch it to a list in claude.ai's settings.

- `too_many_listed_tag_values` (HTTP status 400)

  The tag key already has the maximum number of active values on its list. Archive values in claude.ai's settings first.

- `sandbox_egress_restricted` (HTTP status 403)

  The request came from a Claude sandbox with restricted network access, which is not allowed to make this request. Send it from outside the sandbox, or from a sandbox with unrestricted network access.

## Example

```bash
curl https://api.anthropic.com/v1/organizations/apps/project_tag_keys/$PROJECT_TAG_KEY_ID/values \
    -H 'Content-Type: application/json' \
    -H 'anthropic-version: 2026-10-21' \
    -H 'anthropic-beta: ce-project-tags-2026-10-09' \
    -H "Authorization: Bearer $ANTHROPIC_API_KEY" \
    -d '{
          "value": "x"
        }'
```

### Response (200)

```json
{
  "archived_at": "2019-12-27T18:11:19.117Z",
  "created_at": "2019-12-27T18:11:19.117Z",
  "project_tag_key_id": "project_tag_key_id",
  "type": "project_tag_value",
  "value": "value"
}
```