---
title: Add RBAC Group Member
url: https://platform.claude.com/docs/en/api/beta/organization/rbac_groups/members/add
---

# Add RBAC Group Member

**POST** `/v1/organizations/rbac_groups/{rbac_group_id}/members`

Add a User to an RBAC Group. Membership of groups provisioned by an identity provider (source type `"scim"`) cannot be modified via the API.

The RBAC Groups API is available to Claude Enterprise organizations only.

## Path parameters

- `rbac_group_id: string`

  ID of the RBAC Group.

## Headers

- `"anthropic-version": optional string`

  The version of the Claude API you want to use.

  Read more about versioning and our version history [here](https://platform.claude.com/docs/en/api/versioning?sdk=http).

## Body parameters

- `user_id: string`

  ID of the User.

## Returns

- `BetaRBACGroupMember object`

  - `type: "rbac_group_member"`

    Object type.

    For RBAC Group Members, this is always `"rbac_group_member"`.

    default: rbac_group_member

  - `created_at: string`

    RFC 3339 timestamp of when the User was added to the RBAC Group.

    format: date-time

  - `email: string`

    Email of the User.

  - `rbac_group_id: string`

    ID of the RBAC Group.

  - `user_id: string`

    ID of the User.

## Errors

Any method can also return the general [HTTP errors](https://platform.claude.com/docs/en/api/errors?sdk=http).

Each code below is the value of `error.details.error_code` in the response body.

- `rbac_group_grants_owner_access` (HTTP status 400)

  A role attached to an RBAC Group in the request grants owner access, so this API does not add members to that group (directly or through an invite), remove its members, or delete it. Make the change in the organization's admin settings in Claude.

- `rbac_group_owner_access_unconfirmed` (HTTP status 400)

  The API could not finish checking whether an RBAC Group in the request grants owner access, so it made no change. Retrying the same request will not help. Make the change in the organization's admin settings in Claude.

- `sandbox_egress_restricted` (HTTP status 403)

  The request came from a Claude sandbox with restricted network access, which is not allowed to make this request. Send it from outside the sandbox, or from a sandbox with unrestricted network access.

## Example

```bash
curl https://api.anthropic.com/v1/organizations/rbac_groups/$RBAC_GROUP_ID/members \
    -H 'Content-Type: application/json' \
    -H 'anthropic-version: 2026-10-21' \
    -H "Authorization: Bearer $ANTHROPIC_API_KEY" \
    -d '{
          "user_id": "user_01WxYzAbCdEfGhJkMnPqRsTu"
        }'
```

### Response (200)

```json
{
  "created_at": "2024-10-30T23:58:27.427722Z",
  "email": "user@example.com",
  "rbac_group_id": "rbac_group_012rppKaSVsmTo6NqRDXQXNF",
  "type": "rbac_group_member",
  "user_id": "user_01WxYzAbCdEfGhJkMnPqRsTu"
}
```