---
title: Add Session Resource
url: https://platform.claude.com/docs/en/api/beta/sessions/resources/add
---

# Add Session Resource

**POST** `/v1/sessions/{session_id}/resources`

Add Session Resource

## Path parameters

- `session_id: string`

## Headers

- `"anthropic-version": optional string`

  The version of the Claude API you want to use.

  Read more about versioning and our version history [here](https://platform.claude.com/docs/en/api/versioning?sdk=http).

- `"anthropic-beta": optional array of AnthropicBeta`

  This endpoint is in beta: requests must send `managed-agents-2026-04-01` in this header.

  - `string`

  - `"computer-use-2024-10-22"`

  - `"computer-use-2025-01-24"`

  - `"output-128k-2025-02-19"`

  - `"mcp-client-2025-04-04"`

  - `"mcp-client-2025-11-20"`

  - `"dev-full-thinking-2025-05-14"`

  - `"interleaved-thinking-2025-05-14"`

  - `"code-execution-2025-05-22"`

  - `"context-1m-2025-08-07"`

  - `"context-management-2025-06-27"`

  - `"model-context-window-exceeded-2025-08-26"`

  - `"fast-mode-2026-02-01"`

  - `"output-300k-2026-03-24"`

  - `"user-profiles-2026-03-24"`

  - `"user-profiles-2026-08-18"`

  - `"user-profiles-2026-09-04"`

  - `"advisor-tool-2026-03-01"`

  - `"managed-agents-2026-04-01"`

  - `"dreaming-2026-04-21"`

  - `"thinking-token-count-2026-05-13"`

  - `"server-side-fallback-2026-06-01"`

  - `"server-side-fallback-2026-07-01"`

  - `"fallback-credit-2026-06-01"`

  - `"fallback-credit-2026-07-01"`

  - `"agent-memory-2026-07-22"`

  - `"mid-conversation-tool-changes-2026-07-01"`

  - `"compact-2026-01-12"`

  - `"computer-use-2025-11-24"`

  - `"mcp-tunnels-2026-06-22"`

  - `"structured-outputs-2025-11-13"`

  - `"task-budgets-2026-03-13"`

  - `"thinking-display-updates-2026-08-18"`

  - `"mid-conversation-output-config-2026-07-01"`

  - `"thinking-binding-controls-2026-08-01"`

  - `"mid-conversation-system-clear-at-2026-08-21"`

  - `"compact-2026-09-04"`

  - `"inline-tools-2026-09-15"`

  - `"mcp-client-2026-09-15"`

  - `"ce-plugins-2026-09-01"`

  - `"spend-limit-reads-2026-09-26"`

  - `"telemetry-destinations-2026-08-11"`

  - `"webhooks-2026-10-07"`

  - `"admin-user-sign-out-2026-10-08"`

  - `"message-threads-2026-08-12"`

  - `"analytics-usage-cost-2026-08-24"`

  - `"experimental-claude-tag-2026-10-21"`

  - `"admin-ip-allowlist-2026-10-22"`

  - `"ce-claude-code-managed-settings-2026-10-06"`

  - `"ce-connectors-2026-09-16"`

  - `"ce-project-tags-2026-10-09"`

  - `"efs-2026-10-01"`

  - `"google-managed-data-controls-2026-09-01"`

  - `"mcp-client-2026-11-21"`

  - `"platform-efs-attestation-2026-11-05"`

  - `"resumption-2026-10-08"`

  - `"thinking-display-titles-2026-12-01"`

  - `"user-profiles-billing-2026-10-01"`

- `"anthropic-workspace-id": optional string`

  Optional header to select the Workspace for this request. The value is a Workspace ID (for example, `wrkspc_011CZkZaBF1tNoB5wlCeusgy`).

  Only needed for credentials that can act on more than one Workspace. A credential that belongs to a specific Workspace may omit it; if sent, it must match that Workspace.

## Body parameters

- `file_id: string`

  ID of a previously uploaded file.

  minLength: 1, maxLength: 128

- `type: "file"`

- `mount_path: optional string or null`

  Mount path in the container. Defaults to `/mnt/session/uploads/<file_id>`.

  minLength: 1, maxLength: 4096

## Returns

- `BetaManagedAgentsFileResource object`

  - `type: "file"`

  - `id: string`

  - `created_at: string`

    A timestamp in RFC 3339 format

    format: date-time

  - `file_id: string`

  - `mount_path: string`

  - `updated_at: string`

    A timestamp in RFC 3339 format

    format: date-time

## Example

```bash
curl https://api.anthropic.com/v1/sessions/$SESSION_ID/resources \
    -H 'Content-Type: application/json' \
    -H 'anthropic-version: 2026-10-21' \
    -H 'anthropic-beta: managed-agents-2026-04-01' \
    -H "Authorization: Bearer $ANTHROPIC_API_KEY" \
    -d '{
          "file_id": "file_011CNha8iCJcU1wXNR6q4V8w",
          "type": "file",
          "mount_path": "/uploads/receipt.pdf"
        }'
```

### Response (200)

```json
{
  "id": "sesrsc_011CZkZBJq5dWxk9fVLNcPht",
  "created_at": "2026-03-15T10:00:00Z",
  "file_id": "file_011CNha8iCJcU1wXNR6q4V8w",
  "mount_path": "/uploads/receipt.pdf",
  "type": "file",
  "updated_at": "2026-03-15T10:00:00Z"
}
```

## Example (Claude Platform on AWS)

```bash
curl https://aws-external-anthropic.$AWS_REGION.api.aws/v1/sessions/$SESSION_ID/resources \
    -H 'Content-Type: application/json' \
    -H 'anthropic-version: 2026-10-21' \
    -H 'anthropic-beta: managed-agents-2026-04-01' \
    --aws-sigv4 "aws:amz:$AWS_REGION:aws-external-anthropic" \
    --user "$AWS_ACCESS_KEY_ID:$AWS_SECRET_ACCESS_KEY" \
    -H "x-amz-security-token: $AWS_SESSION_TOKEN" \
    -H "anthropic-workspace-id: $ANTHROPIC_AWS_WORKSPACE_ID" \
    -d '{
          "file_id": "file_011CNha8iCJcU1wXNR6q4V8w",
          "type": "file",
          "mount_path": "/uploads/receipt.pdf"
        }'
```

## Example (Google Cloud, Anthropic managed)

```bash
curl https://claude.googleapis.com/v1/projects/$ANTHROPIC_GOOGLE_CLOUD_PROJECT/locations/global/workspaces/$ANTHROPIC_GOOGLE_CLOUD_WORKSPACE_ID/invoke/v1/sessions/$SESSION_ID/resources \
    -H 'Content-Type: application/json' \
    -H 'anthropic-version: 2026-10-21' \
    -H 'anthropic-beta: managed-agents-2026-04-01' \
    -H "Authorization: Bearer $(gcloud auth application-default print-access-token)" \
    -d '{
          "file_id": "file_011CNha8iCJcU1wXNR6q4V8w",
          "type": "file",
          "mount_path": "/uploads/receipt.pdf"
        }'
```