---
title: Add Workspace To Service Account
url: https://platform.claude.com/docs/en/api/beta/organization/service_accounts/workspaces/add
---

# Add Workspace To Service Account

**POST** `/v1/organizations/service_accounts/{service_account_id}/workspaces`

**Requires an OAuth access token with the `org:admin` scope**, from `ant auth login --scope org:admin` or a workload identity federation rule; Admin API keys are not accepted. See [Manage WIF with the Admin API](https://platform.claude.com/docs/en/manage-claude/wif-admin-api?sdk=http).

Add a service account to a workspace with the given `workspace_role`.

Mirror of `POST /workspaces/{workspace_id}/service_accounts`, addressed
from the service-account side; both create the same membership. If the
service account is already an explicit member of the workspace, its
`workspace_role` is replaced with the value supplied here. Archived
workspaces return 400. Archived service accounts cannot be added and are
rejected.

## Path parameters

- `service_account_id: string`

  ID of the service account.

## Headers

- `"anthropic-version": optional string`

  The version of the Claude API you want to use.

  Read more about versioning and our version history [here](https://platform.claude.com/docs/en/api/versioning?sdk=http).

- `"anthropic-beta": optional array of AnthropicBeta`

  Optional header to specify the beta version(s) you want to use.

  - `string`

  - `"computer-use-2024-10-22"`

  - `"computer-use-2025-01-24"`

  - `"output-128k-2025-02-19"`

  - `"mcp-client-2025-04-04"`

  - `"mcp-client-2025-11-20"`

  - `"dev-full-thinking-2025-05-14"`

  - `"interleaved-thinking-2025-05-14"`

  - `"code-execution-2025-05-22"`

  - `"context-1m-2025-08-07"`

  - `"context-management-2025-06-27"`

  - `"model-context-window-exceeded-2025-08-26"`

  - `"fast-mode-2026-02-01"`

  - `"output-300k-2026-03-24"`

  - `"user-profiles-2026-03-24"`

  - `"user-profiles-2026-08-18"`

  - `"user-profiles-2026-09-04"`

  - `"advisor-tool-2026-03-01"`

  - `"managed-agents-2026-04-01"`

  - `"dreaming-2026-04-21"`

  - `"thinking-token-count-2026-05-13"`

  - `"server-side-fallback-2026-06-01"`

  - `"server-side-fallback-2026-07-01"`

  - `"fallback-credit-2026-06-01"`

  - `"fallback-credit-2026-07-01"`

  - `"agent-memory-2026-07-22"`

  - `"mid-conversation-tool-changes-2026-07-01"`

  - `"compact-2026-01-12"`

  - `"computer-use-2025-11-24"`

  - `"mcp-tunnels-2026-06-22"`

  - `"structured-outputs-2025-11-13"`

  - `"task-budgets-2026-03-13"`

  - `"thinking-display-updates-2026-08-18"`

  - `"mid-conversation-output-config-2026-07-01"`

  - `"thinking-binding-controls-2026-08-01"`

  - `"mid-conversation-system-clear-at-2026-08-21"`

  - `"compact-2026-09-04"`

  - `"inline-tools-2026-09-15"`

  - `"mcp-client-2026-09-15"`

  - `"ce-plugins-2026-09-01"`

  - `"spend-limit-reads-2026-09-26"`

  - `"telemetry-destinations-2026-08-11"`

  - `"webhooks-2026-10-07"`

  - `"admin-user-sign-out-2026-10-08"`

  - `"message-threads-2026-08-12"`

  - `"analytics-usage-cost-2026-08-24"`

  - `"experimental-claude-tag-2026-10-21"`

  - `"admin-ip-allowlist-2026-10-22"`

  - `"ce-claude-code-managed-settings-2026-10-06"`

  - `"ce-connectors-2026-09-16"`

  - `"ce-project-tags-2026-10-09"`

  - `"efs-2026-10-01"`

  - `"google-managed-data-controls-2026-09-01"`

  - `"mcp-client-2026-11-21"`

  - `"platform-efs-attestation-2026-11-05"`

  - `"resumption-2026-10-08"`

  - `"thinking-display-titles-2026-12-01"`

  - `"user-profiles-billing-2026-10-01"`

## Body parameters

- `workspace_id: string`

  Tagged workspace ID to add the service account to.

- `workspace_role: BetaNoBillingWorkspaceRole`

  Role to assign to the service account in this workspace.

  - `"workspace_admin"`

  - `"workspace_developer"`

  - `"workspace_restricted_developer"`

  - `"workspace_user"`

## Returns

- `BetaServiceAccountWorkspaceMember object`

  - `type: "service_account_workspace_member"`

    default: service_account_workspace_member

  - `created_by_actor_id: string or null`

    Tagged ID (`user_...`/`svac_...`) of the actor who created this membership.

  - `implicit: boolean or null`

    True when this is the implicit default-workspace membership every service account has when no explicit membership exists. Implicit memberships have role `workspace_user` and cannot be removed.

  - `service_account_id: string`

    Tagged service account ID (`svac_...`).

  - `workspace_id: string`

    Tagged workspace ID (`wrkspc_...`).

  - `workspace_role: BetaWorkspaceRole`

    Role of the service account in this workspace. Service accounts cannot hold the `workspace_billing` role.

    - `"workspace_admin"`

    - `"workspace_billing"`

    - `"workspace_developer"`

    - `"workspace_restricted_developer"`

    - `"workspace_user"`

## Errors

Any method can also return the general [HTTP errors](https://platform.claude.com/docs/en/api/errors?sdk=http).

Each code below is the value of `error.details.error_code` in the response body.

- `sandbox_egress_restricted` (HTTP status 403)

  The request came from a Claude sandbox with restricted network access, which is not allowed to make this request. Send it from outside the sandbox, or from a sandbox with unrestricted network access.

## Example

```bash
curl https://api.anthropic.com/v1/organizations/service_accounts/$SERVICE_ACCOUNT_ID/workspaces \
    -H 'Content-Type: application/json' \
    -H 'anthropic-version: 2026-10-21' \
    -H "Authorization: Bearer $ANTHROPIC_API_KEY" \
    -d '{
          "workspace_id": "workspace_id",
          "workspace_role": "workspace_admin"
        }'
```

### Response (200)

```json
{
  "created_by_actor_id": "created_by_actor_id",
  "implicit": true,
  "service_account_id": "service_account_id",
  "type": "service_account_workspace_member",
  "workspace_id": "workspace_id",
  "workspace_role": "workspace_admin"
}
```