---
title: Agents (Amazon Bedrock)
url: https://platform.claude.com/docs/en/api/beta/bedrock/agents
---

# Agents (Amazon Bedrock)

To set up the client, see [Claude Managed Agents for Amazon Bedrock](https://platform.claude.com/docs/en/managed-agents/amazon-bedrock?sdk=http).

## Create Agent

**POST** `/anthropic/v1/agents`

Create Agent

### Headers

- `"anthropic-version": optional string`

  The version of the Claude API you want to use.

  Read more about versioning and our version history [here](https://platform.claude.com/docs/en/api/versioning?sdk=http).

- `"anthropic-beta": optional array of AnthropicBeta`

  This endpoint is in beta: requests must send `managed-agents-2026-04-01` in this header.

  - `string`

  - `"computer-use-2024-10-22"`

  - `"computer-use-2025-01-24"`

  - `"output-128k-2025-02-19"`

  - `"mcp-client-2025-04-04"`

  - `"mcp-client-2025-11-20"`

  - `"dev-full-thinking-2025-05-14"`

  - `"interleaved-thinking-2025-05-14"`

  - `"code-execution-2025-05-22"`

  - `"context-1m-2025-08-07"`

  - `"context-management-2025-06-27"`

  - `"model-context-window-exceeded-2025-08-26"`

  - `"fast-mode-2026-02-01"`

  - `"output-300k-2026-03-24"`

  - `"user-profiles-2026-03-24"`

  - `"user-profiles-2026-08-18"`

  - `"user-profiles-2026-09-04"`

  - `"advisor-tool-2026-03-01"`

  - `"managed-agents-2026-04-01"`

  - `"dreaming-2026-04-21"`

  - `"thinking-token-count-2026-05-13"`

  - `"server-side-fallback-2026-06-01"`

  - `"server-side-fallback-2026-07-01"`

  - `"fallback-credit-2026-06-01"`

  - `"fallback-credit-2026-07-01"`

  - `"agent-memory-2026-07-22"`

  - `"mid-conversation-tool-changes-2026-07-01"`

  - `"compact-2026-01-12"`

  - `"computer-use-2025-11-24"`

  - `"mcp-tunnels-2026-06-22"`

  - `"structured-outputs-2025-11-13"`

  - `"task-budgets-2026-03-13"`

  - `"thinking-display-updates-2026-08-18"`

  - `"mid-conversation-output-config-2026-07-01"`

  - `"thinking-binding-controls-2026-08-01"`

  - `"mid-conversation-system-clear-at-2026-08-21"`

  - `"compact-2026-09-04"`

  - `"inline-tools-2026-09-15"`

  - `"mcp-client-2026-09-15"`

  - `"ce-plugins-2026-09-01"`

  - `"spend-limit-reads-2026-09-26"`

  - `"telemetry-destinations-2026-08-11"`

  - `"webhooks-2026-10-07"`

  - `"admin-user-sign-out-2026-10-08"`

  - `"message-threads-2026-08-12"`

  - `"analytics-usage-cost-2026-08-24"`

  - `"experimental-claude-tag-2026-10-21"`

  - `"admin-ip-allowlist-2026-10-22"`

  - `"ce-claude-code-managed-settings-2026-10-06"`

  - `"ce-connectors-2026-09-16"`

  - `"ce-project-tags-2026-10-09"`

  - `"efs-2026-10-01"`

  - `"google-managed-data-controls-2026-09-01"`

  - `"mcp-client-2026-11-21"`

  - `"platform-efs-attestation-2026-11-05"`

  - `"resumption-2026-10-08"`

  - `"thinking-display-titles-2026-12-01"`

  - `"user-profiles-billing-2026-10-01"`

### Body parameters

- `execution_identity: BetaManagedAgentsBedrockExecutionIdentityParams`

  The IAM role, in your account, that a session of this agent can take when its create-session request names no role (see the text of `execution_identity` on create session), as an object: `{"type": "aws_role", "role_arn": "<role ARN>"}`. This field is required: if a create-agent request names no role, or an empty one, Amazon Bedrock refuses it with a 400 error. This field does not limit the roles of the agent's sessions: a create-session request can name another role. It is not the execution role of the session's sandbox. Only a caller that signs in as an IAM role can send a role, so only such a caller can create an agent.

  - `BetaManagedAgentsAWSRoleExecutionIdentityParams object`

    An AWS IAM role principal.

    - `type: "aws_role"`

    - `role_arn: string`

      The IAM role's ARN, e.g. "arn:aws:iam::123456789012:role/my-agent-runner". Maximum 2048 characters.

      maxLength: 2048, pattern: ^arn:aws(-[a-z]+)*:iam::[0-9]{12}:role/[\w+=,.@/-]+$

- `model: string or BetaManagedAgentsBedrockModelConfigParams`

  Model identifier. Amazon Bedrock takes an inference profile ID, such as `us.anthropic.claude-sonnet-5-5`. The prefix of the ID, such as `us.`, `eu.` or `global.`, decides where the model runs. Amazon Bedrock refuses these with a 400 error: a Claude model name (`claude-sonnet-5-5`), an ID with no geography prefix (`anthropic.claude-sonnet-5-5`) and an inference profile ARN. Send the inference profile ID as a string, or as `id` in an object.

  - `string`

  - `BetaManagedAgentsBedrockModelConfigParams object`

    An object that defines additional configuration control over model use

    - `id: string`

      The inference profile ID of the model, such as `us.anthropic.claude-sonnet-5-5`.

      minLength: 1, maxLength: 256

    - `effort: optional "low" or "medium" or "high" or 2 more or BetaManagedAgentsEffortLow or BetaManagedAgentsEffortMedium or 3 more or null`

      How hard Claude works on each inference call. Accepts a bare level string (`"high"`) or `{"type": "high"}`. When omitted, the model's default level applies, if the model has one. An agent update that omits it and sends the stored model ID keeps the stored level, if the model still accepts that level.

      - `"low"`

        Low effort. Favors latency over reasoning depth.

      - `"medium"`

        Medium effort. Balances latency and reasoning depth.

      - `"high"`

        High effort. Favors reasoning depth.

      - `"xhigh"`

        Extra-high effort. Not all models accept this level.

      - `"max"`

        Maximum effort. Favors reasoning depth over latency.

      - `BetaManagedAgentsEffortLow object`

        Low effort. Favors latency over reasoning depth.

        - `type: "low"`

      - `BetaManagedAgentsEffortMedium object`

        Medium effort. Balances latency and reasoning depth.

        - `type: "medium"`

      - `BetaManagedAgentsEffortHigh object`

        High effort. Favors reasoning depth.

        - `type: "high"`

      - `BetaManagedAgentsEffortXHigh object`

        Extra-high effort. Not all models accept this level.

        - `type: "xhigh"`

      - `BetaManagedAgentsEffortMax object`

        Maximum effort. Favors reasoning depth over latency.

        - `type: "max"`

- `name: string`

  Human-readable name for the agent.

  minLength: 1, maxLength: 256

- `description: optional string or null`

  Description of what the agent does.

  maxLength: 2048

- `mcp_servers: optional array of BetaManagedAgentsGatewayMCPServerParams or null`

  MCP servers this agent connects to. Maximum 20. Names must be unique within the array. Every server must be referenced by an `mcp_toolset` in `tools`; unreferenced servers are rejected. Null is treated as an empty array.

  - `BetaManagedAgentsAWSAgentCoreGatewayMCPServerParams object`

    MCP server connection through an Amazon Bedrock AgentCore gateway.

    - `type: "aws_agentcore_gateway"`

    - `gateway_arn: string`

      ARN of the gateway. Each server of an agent names a different gateway.

      minLength: 1, maxLength: 2048, pattern: ^arn:aws:bedrock-agentcore:[a-z]{2}(-[a-z]+)+-[0-9]:[0-9]{12}:gateway/([0-9a-z]-?){1,48}-[0-9a-z]{10}$

    - `name: string`

      Unique name for this server, referenced by mcp_toolset configurations. 1-255 characters.

      minLength: 1, maxLength: 255

- `metadata: optional map[string]`

  Arbitrary key-value metadata. Maximum 16 pairs, keys up to 64 chars, values up to 512 chars.

- `multiagent: optional BetaManagedAgentsBedrockMultiagentParams or null`

  Multiagent orchestration configuration. Amazon Bedrock supports only the `coordinator` type: a request with any other type fails with a 400 error.

  - `BetaManagedAgentsBedrockMultiagentCoordinatorParams object`

    A coordinator topology: the session's primary thread orchestrates work by spawning session threads, each running an agent drawn from the `agents` roster.

    - `type: "coordinator"`

    - `agents: array of BetaManagedAgentsBedrockMultiagentRosterEntryParams`

      Agents the coordinator may spawn as session threads. 1–20 entries. Each entry is an agent ID string, a versioned `{"type":"agent","id","version"}` reference, or `{"type":"self"}` to allow recursive self-invocation. Entries must reference distinct agents (after resolving `self` and string forms); at most one `self`. No two entries can name agents with the same name, in any letter case. Referenced agents must exist, must not be archived, and must not themselves have `multiagent` set (depth limit 1).

      - `string`

      - `BetaManagedAgentsAgentParams object`

        Specification for an Agent. Provide a specific `version` or use the short-form `agent="agent_id"` for the most recent version

        - `type: "agent"`

        - `id: string`

          The `agent` ID.

          minLength: 1, maxLength: 128

        - `version: optional number`

          The specific `agent` version to use. Omit to use the latest version. Must be at least 1 if specified.

          format: int32

      - `BetaManagedAgentsMultiagentSelfParams object`

        Sentinel roster entry meaning "the agent that owns this configuration". Resolved server-side to a concrete agent reference.

        - `type: "self"`

- `skills: optional array of BetaManagedAgentsSandboxSkillParams or null`

  Folders of skills available to the agent. Maximum 20. Null is treated as an empty array.

  - `BetaManagedAgentsSandboxPathSkillParams object`

    A folder in the session's sandbox that contains skills. The session's agent must have the `read` tool enabled.

    - `type: "sandbox_path"`

    - `path: string`

      Absolute path of the folder. Up to 1024 printable ASCII characters, with no ".." segment and no template variable. Not `/mnt/memory` or anything under it, because sessions write there.

      minLength: 1, maxLength: 1024, pattern: ^/[\x20-\x7E]*$

  - `BetaManagedAgentsS3MountSkillParams object`

    An S3 folder that contains skills. It is mounted read-only at `mount_path` each time the session's sandbox starts. If S3 folders and files are not turned on for your account, any request that names this entry fails with a 400 error: ask your AWS contact. The session's `environment_id` must name an AgentCore Runtime on platform version V2, or an endpoint of one, and that runtime's image must be able to mount S3 folders (the Claude Managed Agents for Amazon Bedrock guide shows how to build one). Otherwise the create-session request fails with a 400 error, or every start of the sandbox fails with `s3_mount_error`. The session's agent must have the `read` tool enabled. The sandbox's execution role must be able to list and read the folder. That role is not the one in `execution_identity`.

    - `type: "s3_mount"`

    - `mount_path: string`

      Where the folder is mounted in the sandbox: a path under `/mnt/` of letters, digits, `.`, `_`, `-` and `/`, with no empty, "." or ".." segment and no trailing `/`. Up to 1024 characters, and up to 255 characters in each segment. A segment is the text between two `/`, or the text after the last `/`. Not `/mnt/workspace`, `/mnt/memory`, or anything under either.

      maxLength: 1024, pattern: ^/mnt(/[A-Za-z0-9._-]+)+$

    - `region: string`

      AWS Region of the bucket, such as `us-east-1`.

      minLength: 1, maxLength: 32, pattern: ^[a-z]{2}(-[a-z]+)+-[0-9]+$

    - `s3_uri: string`

      The S3 folder, as `s3://bucket/folder/` with one or more folder names. Up to 1024 characters, with any `{session_id}` filled in. The bucket must be a general purpose bucket. Use the bucket's name, not an access point alias. A folder name can be the template variable `{session_id}`. Send those characters as written: the service replaces them with each session's own ID when that session is created.

      maxLength: 1024, pattern: ^s3://[a-z0-9][a-z0-9.-]{1,61}[a-z0-9](/(\{session_id\}|[A-Za-z0-9][A-Za-z0-9._-]{0,254}))+/?$

- `system: optional string or null`

  System prompt for the agent.

  maxLength: 100000

- `tools: optional array of BetaManagedAgentsBedrockAgentToolParams or null`

  Tool configurations available to the agent. Maximum 256. Null is treated as an empty array. `web_fetch` and `web_search` are not supported on Amazon Bedrock: a `configs` entry that names either fails with a 400 error.

  - `BetaManagedAgentsAgentToolset20260401Params object`

    Configuration for built-in agent tools. Use this to enable or disable groups of tools available to the agent.

    - `type: "agent_toolset_20260401"`

    - `configs: optional array of BetaManagedAgentsAgentToolConfigParams`

      Per-tool configuration overrides.

      - `BetaManagedAgentsBashToolConfigParams object`

        Configuration override for the bash tool.

        - `type: optional "bash"`

        - `name: "bash"`

          Must be "bash".

        - `enabled: optional boolean or null`

          Whether this tool is enabled and available to Claude. Overrides the default_config setting.

        - `permission_policy: optional BetaManagedAgentsAlwaysAllowPolicy or BetaManagedAgentsAlwaysAskPolicy or BetaManagedAgentsAutoPolicy or null`

          Permission policy for this tool. Controls whether tool calls are auto-approved or require confirmation.

          - `BetaManagedAgentsAlwaysAllowPolicy object`

            Tool calls are automatically approved without user confirmation.

            - `type: "always_allow"`

          - `BetaManagedAgentsAlwaysAskPolicy object`

            Tool calls require user confirmation before execution.

            - `type: "always_ask"`

          - `BetaManagedAgentsAutoPolicy object`

            The server decides each tool call individually: it judges, from the tool, its input, and the session content so far, whether the call is safe to execute or high-risk, and evaluates it to allow when judged safe and to deny when judged high-risk. A call the server cannot reach a judgement on evaluates to ask, or for some causes to deny, for example when the organization is out of credits or has reached a spend limit.

            - `type: "auto"`

      - `BetaManagedAgentsEditToolConfigParams object`

        Configuration override for the edit tool.

        - `type: optional "edit"`

        - `name: "edit"`

          Must be "edit".

        - `enabled: optional boolean or null`

          Whether this tool is enabled and available to Claude. Overrides the default_config setting.

        - `permission_policy: optional BetaManagedAgentsAlwaysAllowPolicy or BetaManagedAgentsAlwaysAskPolicy or BetaManagedAgentsAutoPolicy or null`

          Permission policy for this tool. Controls whether tool calls are auto-approved or require confirmation.

          - `BetaManagedAgentsAlwaysAllowPolicy object`

            Tool calls are automatically approved without user confirmation.

          - `BetaManagedAgentsAlwaysAskPolicy object`

            Tool calls require user confirmation before execution.

          - `BetaManagedAgentsAutoPolicy object`

            The server decides each tool call individually: it judges, from the tool, its input, and the session content so far, whether the call is safe to execute or high-risk, and evaluates it to allow when judged safe and to deny when judged high-risk. A call the server cannot reach a judgement on evaluates to ask, or for some causes to deny, for example when the organization is out of credits or has reached a spend limit.

      - `BetaManagedAgentsReadToolConfigParams object`

        Configuration override for the read tool.

        - `type: optional "read"`

        - `name: "read"`

          Must be "read".

        - `enabled: optional boolean or null`

          Whether this tool is enabled and available to Claude. Overrides the default_config setting.

        - `permission_policy: optional BetaManagedAgentsAlwaysAllowPolicy or BetaManagedAgentsAlwaysAskPolicy or BetaManagedAgentsAutoPolicy or null`

          Permission policy for this tool. Controls whether tool calls are auto-approved or require confirmation.

          - `BetaManagedAgentsAlwaysAllowPolicy object`

            Tool calls are automatically approved without user confirmation.

          - `BetaManagedAgentsAlwaysAskPolicy object`

            Tool calls require user confirmation before execution.

          - `BetaManagedAgentsAutoPolicy object`

            The server decides each tool call individually: it judges, from the tool, its input, and the session content so far, whether the call is safe to execute or high-risk, and evaluates it to allow when judged safe and to deny when judged high-risk. A call the server cannot reach a judgement on evaluates to ask, or for some causes to deny, for example when the organization is out of credits or has reached a spend limit.

      - `BetaManagedAgentsWriteToolConfigParams object`

        Configuration override for the write tool.

        - `type: optional "write"`

        - `name: "write"`

          Must be "write".

        - `enabled: optional boolean or null`

          Whether this tool is enabled and available to Claude. Overrides the default_config setting.

        - `permission_policy: optional BetaManagedAgentsAlwaysAllowPolicy or BetaManagedAgentsAlwaysAskPolicy or BetaManagedAgentsAutoPolicy or null`

          Permission policy for this tool. Controls whether tool calls are auto-approved or require confirmation.

          - `BetaManagedAgentsAlwaysAllowPolicy object`

            Tool calls are automatically approved without user confirmation.

          - `BetaManagedAgentsAlwaysAskPolicy object`

            Tool calls require user confirmation before execution.

          - `BetaManagedAgentsAutoPolicy object`

            The server decides each tool call individually: it judges, from the tool, its input, and the session content so far, whether the call is safe to execute or high-risk, and evaluates it to allow when judged safe and to deny when judged high-risk. A call the server cannot reach a judgement on evaluates to ask, or for some causes to deny, for example when the organization is out of credits or has reached a spend limit.

      - `BetaManagedAgentsGlobToolConfigParams object`

        Configuration override for the glob tool.

        - `type: optional "glob"`

        - `name: "glob"`

          Must be "glob".

        - `enabled: optional boolean or null`

          Whether this tool is enabled and available to Claude. Overrides the default_config setting.

        - `permission_policy: optional BetaManagedAgentsAlwaysAllowPolicy or BetaManagedAgentsAlwaysAskPolicy or BetaManagedAgentsAutoPolicy or null`

          Permission policy for this tool. Controls whether tool calls are auto-approved or require confirmation.

          - `BetaManagedAgentsAlwaysAllowPolicy object`

            Tool calls are automatically approved without user confirmation.

          - `BetaManagedAgentsAlwaysAskPolicy object`

            Tool calls require user confirmation before execution.

          - `BetaManagedAgentsAutoPolicy object`

            The server decides each tool call individually: it judges, from the tool, its input, and the session content so far, whether the call is safe to execute or high-risk, and evaluates it to allow when judged safe and to deny when judged high-risk. A call the server cannot reach a judgement on evaluates to ask, or for some causes to deny, for example when the organization is out of credits or has reached a spend limit.

      - `BetaManagedAgentsGrepToolConfigParams object`

        Configuration override for the grep tool.

        - `type: optional "grep"`

        - `name: "grep"`

          Must be "grep".

        - `enabled: optional boolean or null`

          Whether this tool is enabled and available to Claude. Overrides the default_config setting.

        - `permission_policy: optional BetaManagedAgentsAlwaysAllowPolicy or BetaManagedAgentsAlwaysAskPolicy or BetaManagedAgentsAutoPolicy or null`

          Permission policy for this tool. Controls whether tool calls are auto-approved or require confirmation.

          - `BetaManagedAgentsAlwaysAllowPolicy object`

            Tool calls are automatically approved without user confirmation.

          - `BetaManagedAgentsAlwaysAskPolicy object`

            Tool calls require user confirmation before execution.

          - `BetaManagedAgentsAutoPolicy object`

            The server decides each tool call individually: it judges, from the tool, its input, and the session content so far, whether the call is safe to execute or high-risk, and evaluates it to allow when judged safe and to deny when judged high-risk. A call the server cannot reach a judgement on evaluates to ask, or for some causes to deny, for example when the organization is out of credits or has reached a spend limit.

      - `BetaManagedAgentsWebFetchToolConfigParams object`

        Configuration override for the web_fetch tool.

        - `type: optional "web_fetch"`

        - `name: "web_fetch"`

          Must be "web_fetch".

        - `allowed_domains: optional array of string`

          Only fetch URLs whose host is one of these domains or a subdomain of one. Each entry is a plain hostname like "docs.example.com" (no scheme, port, or path). At most 64 entries; an empty list is rejected (omit the field instead). Cannot be combined with blocked_domains.

        - `blocked_domains: optional array of string`

          Never fetch URLs whose host is one of these domains or a subdomain of one. Each entry is a plain hostname like "ads.example.com" (no scheme, port, or path). At most 64 entries; an empty list is rejected (omit the field instead). Cannot be combined with allowed_domains.

        - `enabled: optional boolean or null`

          Whether this tool is enabled and available to Claude. Overrides the default_config setting.

        - `max_content_tokens: optional number or null`

          Maximum number of tokens of fetched text content to include in context per call. Does not apply to binary content such as PDFs.

          format: int32

        - `permission_policy: optional BetaManagedAgentsAlwaysAllowPolicy or BetaManagedAgentsAlwaysAskPolicy or BetaManagedAgentsAutoPolicy or null`

          Permission policy for this tool. Controls whether tool calls are auto-approved or require confirmation.

          - `BetaManagedAgentsAlwaysAllowPolicy object`

            Tool calls are automatically approved without user confirmation.

          - `BetaManagedAgentsAlwaysAskPolicy object`

            Tool calls require user confirmation before execution.

          - `BetaManagedAgentsAutoPolicy object`

            The server decides each tool call individually: it judges, from the tool, its input, and the session content so far, whether the call is safe to execute or high-risk, and evaluates it to allow when judged safe and to deny when judged high-risk. A call the server cannot reach a judgement on evaluates to ask, or for some causes to deny, for example when the organization is out of credits or has reached a spend limit.

        - `url_sources: optional BetaManagedAgentsWebFetchURLSourcesParams or null`

          Which sources contribute URLs the tool may fetch. Omit to allow every source.

          - `client_tool_results: optional BetaManagedAgentsWebFetchURLSourceToolFilterParams or null`

            Which custom tools' results contribute URLs that may be fetched: "all" (the default), "none", or an only or except list. Each name in a list must be a custom tool in the same tools array.

            - `BetaManagedAgentsWebFetchURLSourceShorthand = "all" or "none"`

              String form of a url_sources value that has no field other than its type: "all" means {"type": "all"} and "none" means {"type": "none"}.

              - `"all"`

              - `"none"`

            - `BetaManagedAgentsWebFetchURLSourceToolFilter = BetaManagedAgentsWebFetchURLSourceAll or BetaManagedAgentsWebFetchURLSourceNone or BetaManagedAgentsWebFetchURLSourceOnly or BetaManagedAgentsWebFetchURLSourceExcept`

              Which tools' results contribute URLs that may be fetched.

              - `BetaManagedAgentsWebFetchURLSourceAll object`

                Every URL from this source may be fetched. This is the default.

                - `type: "all"`

              - `BetaManagedAgentsWebFetchURLSourceNone object`

                This source contributes no URLs that may be fetched.

                - `type: "none"`

              - `BetaManagedAgentsWebFetchURLSourceOnly object`

                Only the named tools' results contribute URLs that may be fetched.

                - `type: "only"`

                - `tools: array of BetaManagedAgentsWebFetchURLSourceToolReference`

                  The tools whose results contribute. Between 1 and 128 entries, each with a different name. An empty list is rejected; use "none" to allow no tool's results.

                  - `type: "tool_reference"`

                    Must be "tool_reference".

                  - `name: string`

                    Name of the tool. Compared exactly, so upper and lower case letters are different.

                    minLength: 1, maxLength: 128

              - `BetaManagedAgentsWebFetchURLSourceExcept object`

                Every tool's results contribute URLs that may be fetched, except the named tools' results.

                - `type: "except"`

                - `tools: array of BetaManagedAgentsWebFetchURLSourceToolReference`

                  The tools whose results do not contribute. Between 1 and 128 entries, each with a different name. An empty list is rejected; use "all" to leave out no tool's results.

                  - `type: "tool_reference"`

                    Must be "tool_reference".

                  - `name: string`

                    Name of the tool. Compared exactly, so upper and lower case letters are different.

                    minLength: 1, maxLength: 128

          - `server_tool_results: optional BetaManagedAgentsWebFetchURLSourceToolFilterParams or null`

            Which of the web_search and web_fetch tools' results contribute URLs that may be fetched: "all" (the default), "none", or an only or except list. Each name in a list must be "web_search" or "web_fetch".

          - `user_input: optional BetaManagedAgentsWebFetchURLSourceUserInputParams or null`

            Whether URLs in the text of user messages may be fetched: "all" (the default) or "none".

            - `BetaManagedAgentsWebFetchURLSourceShorthand = "all" or "none"`

              String form of a url_sources value that has no field other than its type: "all" means {"type": "all"} and "none" means {"type": "none"}.

            - `BetaManagedAgentsWebFetchURLSourceUserInput = BetaManagedAgentsWebFetchURLSourceAll or BetaManagedAgentsWebFetchURLSourceNone`

              Whether URLs in the text of user messages may be fetched.

              - `BetaManagedAgentsWebFetchURLSourceAll object`

                Every URL from this source may be fetched. This is the default.

              - `BetaManagedAgentsWebFetchURLSourceNone object`

                This source contributes no URLs that may be fetched.

      - `BetaManagedAgentsWebSearchToolConfigParams object`

        Configuration override for the web_search tool.

        - `type: optional "web_search"`

        - `name: "web_search"`

          Must be "web_search".

        - `allowed_domains: optional array of string`

          Only return search results whose host is one of these domains or a subdomain of one. Each entry is a plain hostname like "docs.example.com" (no scheme or port; an optional path suffix is accepted). At most 64 entries; an empty list is rejected (omit the field instead). Cannot be combined with blocked_domains.

        - `blocked_domains: optional array of string`

          Never return search results whose host is one of these domains or a subdomain of one. Each entry is a plain hostname like "ads.example.com" (no scheme or port; an optional path suffix is accepted). At most 64 entries; an empty list is rejected (omit the field instead). Cannot be combined with allowed_domains.

        - `enabled: optional boolean or null`

          Whether this tool is enabled and available to Claude. Overrides the default_config setting.

        - `permission_policy: optional BetaManagedAgentsAlwaysAllowPolicy or BetaManagedAgentsAlwaysAskPolicy or BetaManagedAgentsAutoPolicy or null`

          Permission policy for this tool. Controls whether tool calls are auto-approved or require confirmation.

          - `BetaManagedAgentsAlwaysAllowPolicy object`

            Tool calls are automatically approved without user confirmation.

          - `BetaManagedAgentsAlwaysAskPolicy object`

            Tool calls require user confirmation before execution.

          - `BetaManagedAgentsAutoPolicy object`

            The server decides each tool call individually: it judges, from the tool, its input, and the session content so far, whether the call is safe to execute or high-risk, and evaluates it to allow when judged safe and to deny when judged high-risk. A call the server cannot reach a judgement on evaluates to ask, or for some causes to deny, for example when the organization is out of credits or has reached a spend limit.

        - `user_location: optional BetaManagedAgentsUserLocation or null`

          Approximate user location for search result localization.

          - `type: "approximate"`

            Location precision. Only "approximate" is supported.

          - `city: optional string or null`

            City name.

            minLength: 1, maxLength: 255

          - `country: optional string or null`

            Two-letter ISO 3166-1 country code, uppercase.

            pattern: ^[A-Z]{2}$

          - `region: optional string or null`

            Region or state name.

            minLength: 1, maxLength: 255

          - `timezone: optional string or null`

            IANA timezone identifier, e.g. "America/Los_Angeles".

            minLength: 1, maxLength: 255

    - `default_config: optional BetaManagedAgentsAgentToolsetDefaultConfigParams or null`

      Default configuration applied to all tools in this set.

      - `enabled: optional boolean or null`

        Whether tools are enabled and available to Claude by default. Defaults to true if not specified.

      - `permission_policy: optional BetaManagedAgentsAlwaysAllowPolicy or BetaManagedAgentsAlwaysAskPolicy or BetaManagedAgentsAutoPolicy or null`

        Default permission policy for tools. Controls whether tool calls are auto-approved or require confirmation.

        - `BetaManagedAgentsAlwaysAllowPolicy object`

          Tool calls are automatically approved without user confirmation.

        - `BetaManagedAgentsAlwaysAskPolicy object`

          Tool calls require user confirmation before execution.

        - `BetaManagedAgentsAutoPolicy object`

          The server decides each tool call individually: it judges, from the tool, its input, and the session content so far, whether the call is safe to execute or high-risk, and evaluates it to allow when judged safe and to deny when judged high-risk. A call the server cannot reach a judgement on evaluates to ask, or for some causes to deny, for example when the organization is out of credits or has reached a spend limit.

  - `BetaManagedAgentsMCPToolsetParams object`

    Configuration for tools from an MCP server defined in `mcp_servers`.

    - `type: "mcp_toolset"`

    - `mcp_server_name: string`

      Name of the MCP server. Must match a server name from the mcp_servers array. 1-255 characters.

      minLength: 1, maxLength: 255

    - `configs: optional array of BetaManagedAgentsMCPToolConfigParams`

      Per-tool configuration overrides.

      - `name: string`

        Name of the MCP tool to configure. 1-128 characters.

        minLength: 1, maxLength: 128

      - `enabled: optional boolean or null`

        Whether this tool is enabled. Overrides the `default_config` setting.

      - `permission_policy: optional BetaManagedAgentsAlwaysAllowPolicy or BetaManagedAgentsAlwaysAskPolicy or BetaManagedAgentsAutoPolicy or null`

        Permission policy for this tool. Overrides the `default_config` setting.

        - `BetaManagedAgentsAlwaysAllowPolicy object`

          Tool calls are automatically approved without user confirmation.

        - `BetaManagedAgentsAlwaysAskPolicy object`

          Tool calls require user confirmation before execution.

        - `BetaManagedAgentsAutoPolicy object`

          The server decides each tool call individually: it judges, from the tool, its input, and the session content so far, whether the call is safe to execute or high-risk, and evaluates it to allow when judged safe and to deny when judged high-risk. A call the server cannot reach a judgement on evaluates to ask, or for some causes to deny, for example when the organization is out of credits or has reached a spend limit.

    - `default_config: optional BetaManagedAgentsMCPToolsetDefaultConfigParams or null`

      Default configuration for all tools from this server.

      - `enabled: optional boolean or null`

        Whether tools are enabled by default. Defaults to true if not specified.

      - `permission_policy: optional BetaManagedAgentsAlwaysAllowPolicy or BetaManagedAgentsAlwaysAskPolicy or BetaManagedAgentsAutoPolicy or null`

        Default permission policy for tools from this server.

        - `BetaManagedAgentsAlwaysAllowPolicy object`

          Tool calls are automatically approved without user confirmation.

        - `BetaManagedAgentsAlwaysAskPolicy object`

          Tool calls require user confirmation before execution.

        - `BetaManagedAgentsAutoPolicy object`

          The server decides each tool call individually: it judges, from the tool, its input, and the session content so far, whether the call is safe to execute or high-risk, and evaluates it to allow when judged safe and to deny when judged high-risk. A call the server cannot reach a judgement on evaluates to ask, or for some causes to deny, for example when the organization is out of credits or has reached a spend limit.

  - `BetaManagedAgentsCustomToolParams object`

    A custom tool that the API client runs rather than the agent. Calls reach the client as `agent.custom_tool_use` events, and each event says what the client does next. The tool's `permission_policy` sets how the server decides each call: it allows the call (`always_allow`), asks for a `user.tool_confirmation` first (`always_ask`), or judges each call and can allow it, ask or refuse it (`auto`).

    - `type: "custom"`

    - `description: string`

      Description of what the tool does, shown to the agent to help it decide when to use the tool.

      minLength: 1

    - `input_schema: BetaManagedAgentsCustomToolInputSchema`

      JSON Schema defining the expected input parameters for the tool.

      - `type: "object"`

      - `properties: optional map[unknown] or null`

      - `required: optional array of string or null`

    - `name: string`

      Unique name for the tool. 1-128 characters; letters, digits, underscores, and hyphens.

      minLength: 1, maxLength: 128, pattern: ^[a-zA-Z0-9_-]{1,128}$

    - `permission_policy: optional BetaManagedAgentsAlwaysAllowPolicy or BetaManagedAgentsAlwaysAskPolicy or BetaManagedAgentsAutoPolicy or null`

      Permission policy for this tool, evaluated by the server for each call. The decision is in `evaluated_permission` on the call's `agent.custom_tool_use` event. On allow the client runs the tool and sends `user.custom_tool_result`. On ask the client first answers with `user.tool_confirmation` naming the event id and, if it allowed the call, runs the tool and sends `user.custom_tool_result` for the same id. On deny the client does not run the tool: the server closes the call with an error result itself, any result the client sends for that id has no effect, and the agent continues. Defaults to always_allow.

      - `BetaManagedAgentsAlwaysAllowPolicy object`

        Tool calls are automatically approved without user confirmation.

      - `BetaManagedAgentsAlwaysAskPolicy object`

        Tool calls require user confirmation before execution.

      - `BetaManagedAgentsAutoPolicy object`

        The server decides each tool call individually: it judges, from the tool, its input, and the session content so far, whether the call is safe to execute or high-risk, and evaluates it to allow when judged safe and to deny when judged high-risk. A call the server cannot reach a judgement on evaluates to ask, or for some causes to deny, for example when the organization is out of credits or has reached a spend limit.

  - `BetaManagedAgentsMemoryToolset20261030Params object`

    Gives an agent the memory tools, through which it reads and writes the memory stores attached to its session. An entry with `type` alone enables every memory tool with `always_allow`.

    A thread is offered a memory tool only if its own agent's entry enables it and the session has a `memory_store` resource. A writing tool also needs a store attached `read_write`.

    - `type: "memory_toolset_20261030"`

    - `configs: optional array of BetaManagedAgentsMemoryToolConfigParams or null`

      Per-tool configuration overrides. Null is treated as an empty array.

      - `type: optional BetaManagedAgentsMemoryToolName`

        Optional. Must equal `name`.

        - `"memory_list"`

        - `"memory_read"`

        - `"memory_search"`

        - `"memory_write"`

        - `"memory_str_replace"`

        - `"memory_append"`

        - `"memory_delete"`

      - `name: BetaManagedAgentsMemoryToolName`

        The memory tool this entry configures. At most one entry per tool.

      - `enabled: optional boolean or null`

        Whether this tool is enabled and available to Claude. Overrides the default_config setting.

      - `permission_policy: optional BetaManagedAgentsAlwaysAllowPolicy or BetaManagedAgentsAlwaysAskPolicy or BetaManagedAgentsAutoPolicy or null`

        Permission policy for this tool. Overrides the default_config setting.

        - `BetaManagedAgentsAlwaysAllowPolicy object`

          Tool calls are automatically approved without user confirmation.

        - `BetaManagedAgentsAlwaysAskPolicy object`

          Tool calls require user confirmation before execution.

        - `BetaManagedAgentsAutoPolicy object`

          The server decides each tool call individually: it judges, from the tool, its input, and the session content so far, whether the call is safe to execute or high-risk, and evaluates it to allow when judged safe and to deny when judged high-risk. A call the server cannot reach a judgement on evaluates to ask, or for some causes to deny, for example when the organization is out of credits or has reached a spend limit.

    - `default_config: optional BetaManagedAgentsAgentToolsetDefaultConfigParams or null`

      Default configuration applied to all tools in this set. Defaults: `enabled` true, `permission_policy` `always_allow`.

### Returns

- `BetaManagedAgentsBedrockAgent object`

  A Managed Agents `agent` on Amazon Bedrock.

  - `type: "agent"`

  - `id: string`

    Unique identifier of the agent.

    pattern: ^agent_(local_)?01[1-9A-HJ-NP-Za-km-z]{22}$

  - `archived_at: string or null`

    When the agent was archived. Null if not archived.

    format: date-time

  - `created_at: string`

    When version 1 was created. The same on every version.

    format: date-time

  - `created_by: BetaManagedAgentsCallerIdentity or null`

    The caller that created the agent. The same on every version. Null when no creator was recorded.

    - `BetaManagedAgentsPersonActor object`

      A person who signed in through an identity provider.

      - `type: "person_actor"`

      - `issuer: string`

        The person's identity provider.

        maxLength: 512

      - `subject: string`

        The person's subject at that identity provider.

        maxLength: 1024

    - `BetaManagedAgentsRoleActor object`

      An IAM role.

      - `type: "role_actor"`

      - `arn: string`

        The IAM role's ARN.

        maxLength: 768

      - `role_id: string`

        The IAM role's unique ID.

        maxLength: 128

    - `BetaManagedAgentsIAMUserActor object`

      An IAM user.

      - `type: "iam_user_actor"`

      - `arn: string`

        The IAM user's ARN at the time of the request. Renaming the user changes its ARN and not its ID.

        maxLength: 768

      - `iam_user_id: string`

        The IAM user's unique ID.

        maxLength: 128

    - `BetaManagedAgentsRootUserActor object`

      The root user of an AWS account.

      - `type: "root_user_actor"`

      - `arn: string`

        The root user's ARN.

        maxLength: 768

  - `description: string or null`

    Description of what the agent does. Null until set.

  - `mcp_servers: array of BetaManagedAgentsGatewayMCPServer`

    MCP servers the agent connects to.

    - `BetaManagedAgentsAWSAgentCoreGatewayMCPServer object`

      MCP server connection through an Amazon Bedrock AgentCore gateway as returned in API responses.

      - `type: "aws_agentcore_gateway"`

      - `gateway_arn: string`

        ARN of the gateway.

      - `name: string`

        Unique name of this server, referenced by mcp_toolset configurations.

  - `metadata: map[string]`

    Arbitrary key-value metadata.

  - `model: BetaManagedAgentsModelConfig`

    Model the agent uses.

    - `id: BetaManagedAgentsModel`

      The model that will power your agent.

      See [models](https://docs.anthropic.com/en/docs/models-overview) for additional details and options.

      - `"claude-opus-5-6"`

        Powerful intelligence for coding, knowledge work, and long-running agents

      - `"claude-sonnet-5-6"`

        Efficient model for coding and agents

      - `"claude-fable-5-2"`

        Built for the most ambitious work in coding, enterprise workflows, and the sciences

      - `"claude-haiku-5-5"`

        Fastest model for high-volume, real-time tasks

      - `"claude-sonnet-5-5"`

        Efficient model for coding and agents

      - `"claude-opus-5-5"`

        Powerful intelligence for coding, knowledge work, and long-running agents

      - `"claude-fable-5-1"`

        Frontier intelligence for ambitious tasks across coding, scientific discovery, and enterprise workflows

      - `"claude-sonnet-5"`

        Efficient model for coding and agents

      - `"claude-fable-5"`

        Next generation of intelligence for the hardest knowledge work and coding problems

      - `"claude-opus-5"`

        Powerful intelligence for long-running agents and coding

      - `"claude-opus-4-8"`

        Powerful intelligence for long-running agents and coding

      - `"claude-opus-4-7"`

        Powerful intelligence for long-running agents and coding

      - `"claude-opus-4-6"`

        Powerful intelligence for long-running agents and coding

      - `"claude-sonnet-4-6"`

        Best combination of speed and intelligence

      - `"claude-haiku-4-5"`

      - `"claude-haiku-4-5-20251001"`

      - `"claude-opus-4-5"`

        **Deprecated**: Will reach end-of-life on January 22, 2027. Please migrate to claude-opus-5-5. Visit https://docs.anthropic.com/en/docs/resources/model-deprecations for more information.

        Powerful intelligence for long-running agents and coding

      - `"claude-opus-4-5-20251101"`

        **Deprecated**: Will reach end-of-life on January 22, 2027. Please migrate to claude-opus-5-5. Visit https://docs.anthropic.com/en/docs/resources/model-deprecations for more information.

        Powerful intelligence for long-running agents and coding

      - `string`

    - `effort: optional BetaManagedAgentsEffortLow or BetaManagedAgentsEffortMedium or BetaManagedAgentsEffortHigh or 2 more`

      How hard Claude works on each inference call. One of `low`, `medium`, `high`, `xhigh`, `max`. Always present; resolved to the per-model default at save time when not supplied.

      - `BetaManagedAgentsEffortLow object`

        Low effort. Favors latency over reasoning depth.

        - `type: "low"`

      - `BetaManagedAgentsEffortMedium object`

        Medium effort. Balances latency and reasoning depth.

        - `type: "medium"`

      - `BetaManagedAgentsEffortHigh object`

        High effort. Favors reasoning depth.

        - `type: "high"`

      - `BetaManagedAgentsEffortXHigh object`

        Extra-high effort. Not all models accept this level.

        - `type: "xhigh"`

      - `BetaManagedAgentsEffortMax object`

        Maximum effort. Favors reasoning depth over latency.

        - `type: "max"`

    - `inference_geo: optional string`

      Geographic region for model inference. When unset, requests fall through to the workspace's default_inference_geo.

    - `speed: optional "standard" or "fast"`

      Inference speed mode. `fast` provides significantly faster output token generation at premium pricing. Defaults to `standard`. Not all models support `fast`; invalid combinations are rejected at create time.

      - `"standard"`

      - `"fast"`

  - `multiagent: BetaManagedAgentsBedrockMultiagent or null`

    Multiagent orchestration configuration. Null when the agent is single-threaded.

    - `BetaManagedAgentsBedrockMultiagentCoordinator object`

      Resolved coordinator topology with a concrete agent roster.

      - `type: "coordinator"`

      - `agents: array of BetaManagedAgentsBedrockMultiagentRosterEntry`

        Agents the coordinator may spawn as session threads, each resolved to a specific version.

        - `BetaManagedAgentsAgentReference object`

          A resolved agent reference with a concrete version.

          - `type: "agent"`

          - `id: string`

          - `version: number`

            format: int32

  - `name: string`

    Human-readable name of the agent.

  - `resource_arn: string or null`

    ARN of the agent itself, not of an IAM role. It never changes. Null for an agent that was created without one.

    maxLength: 512

  - `skills: array of BetaManagedAgentsSandboxSkill`

    Folders of skills available to the agent.

    - `BetaManagedAgentsSandboxPathSkill object`

      A folder in the session's sandbox that contains skills, as returned in API responses.

      - `type: "sandbox_path"`

      - `path: string`

        Absolute path of the folder.

    - `BetaManagedAgentsS3MountSkill object`

      An S3 folder that contains skills, as returned in API responses.

      - `type: "s3_mount"`

      - `mount_path: string`

        Where the folder is mounted in the sandbox.

      - `region: string`

        AWS Region of the bucket.

      - `s3_uri: string`

        The S3 folder, with exactly one trailing `/`. `{session_id}` is returned as written.

  - `system: string or null`

    System prompt. Null until set.

  - `tools: array of BetaManagedAgentsBedrockAgentTool`

    Tool configurations available to the agent, with every default filled in.

    - `BetaManagedAgentsAgentToolset20260401 object`

      - `type: "agent_toolset_20260401"`

      - `configs: array of BetaManagedAgentsAgentToolConfig`

        - `BetaManagedAgentsBashToolConfig object`

          Configuration for the bash tool.

          - `type: "bash"`

          - `enabled: boolean`

          - `name: "bash"`

          - `permission_policy: BetaManagedAgentsAlwaysAllowPolicy or BetaManagedAgentsAlwaysAskPolicy or BetaManagedAgentsAutoPolicy`

            Permission policy for tool execution.

            - `BetaManagedAgentsAlwaysAllowPolicy object`

              Tool calls are automatically approved without user confirmation.

              - `type: "always_allow"`

            - `BetaManagedAgentsAlwaysAskPolicy object`

              Tool calls require user confirmation before execution.

              - `type: "always_ask"`

            - `BetaManagedAgentsAutoPolicy object`

              The server decides each tool call individually: it judges, from the tool, its input, and the session content so far, whether the call is safe to execute or high-risk, and evaluates it to allow when judged safe and to deny when judged high-risk. A call the server cannot reach a judgement on evaluates to ask, or for some causes to deny, for example when the organization is out of credits or has reached a spend limit.

              - `type: "auto"`

        - `BetaManagedAgentsEditToolConfig object`

          Configuration for the edit tool.

          - `type: "edit"`

          - `enabled: boolean`

          - `name: "edit"`

          - `permission_policy: BetaManagedAgentsAlwaysAllowPolicy or BetaManagedAgentsAlwaysAskPolicy or BetaManagedAgentsAutoPolicy`

            Permission policy for tool execution.

            - `BetaManagedAgentsAlwaysAllowPolicy object`

              Tool calls are automatically approved without user confirmation.

            - `BetaManagedAgentsAlwaysAskPolicy object`

              Tool calls require user confirmation before execution.

            - `BetaManagedAgentsAutoPolicy object`

              The server decides each tool call individually: it judges, from the tool, its input, and the session content so far, whether the call is safe to execute or high-risk, and evaluates it to allow when judged safe and to deny when judged high-risk. A call the server cannot reach a judgement on evaluates to ask, or for some causes to deny, for example when the organization is out of credits or has reached a spend limit.

        - `BetaManagedAgentsReadToolConfig object`

          Configuration for the read tool.

          - `type: "read"`

          - `enabled: boolean`

          - `name: "read"`

          - `permission_policy: BetaManagedAgentsAlwaysAllowPolicy or BetaManagedAgentsAlwaysAskPolicy or BetaManagedAgentsAutoPolicy`

            Permission policy for tool execution.

            - `BetaManagedAgentsAlwaysAllowPolicy object`

              Tool calls are automatically approved without user confirmation.

            - `BetaManagedAgentsAlwaysAskPolicy object`

              Tool calls require user confirmation before execution.

            - `BetaManagedAgentsAutoPolicy object`

              The server decides each tool call individually: it judges, from the tool, its input, and the session content so far, whether the call is safe to execute or high-risk, and evaluates it to allow when judged safe and to deny when judged high-risk. A call the server cannot reach a judgement on evaluates to ask, or for some causes to deny, for example when the organization is out of credits or has reached a spend limit.

        - `BetaManagedAgentsWriteToolConfig object`

          Configuration for the write tool.

          - `type: "write"`

          - `enabled: boolean`

          - `name: "write"`

          - `permission_policy: BetaManagedAgentsAlwaysAllowPolicy or BetaManagedAgentsAlwaysAskPolicy or BetaManagedAgentsAutoPolicy`

            Permission policy for tool execution.

            - `BetaManagedAgentsAlwaysAllowPolicy object`

              Tool calls are automatically approved without user confirmation.

            - `BetaManagedAgentsAlwaysAskPolicy object`

              Tool calls require user confirmation before execution.

            - `BetaManagedAgentsAutoPolicy object`

              The server decides each tool call individually: it judges, from the tool, its input, and the session content so far, whether the call is safe to execute or high-risk, and evaluates it to allow when judged safe and to deny when judged high-risk. A call the server cannot reach a judgement on evaluates to ask, or for some causes to deny, for example when the organization is out of credits or has reached a spend limit.

        - `BetaManagedAgentsGlobToolConfig object`

          Configuration for the glob tool.

          - `type: "glob"`

          - `enabled: boolean`

          - `name: "glob"`

          - `permission_policy: BetaManagedAgentsAlwaysAllowPolicy or BetaManagedAgentsAlwaysAskPolicy or BetaManagedAgentsAutoPolicy`

            Permission policy for tool execution.

            - `BetaManagedAgentsAlwaysAllowPolicy object`

              Tool calls are automatically approved without user confirmation.

            - `BetaManagedAgentsAlwaysAskPolicy object`

              Tool calls require user confirmation before execution.

            - `BetaManagedAgentsAutoPolicy object`

              The server decides each tool call individually: it judges, from the tool, its input, and the session content so far, whether the call is safe to execute or high-risk, and evaluates it to allow when judged safe and to deny when judged high-risk. A call the server cannot reach a judgement on evaluates to ask, or for some causes to deny, for example when the organization is out of credits or has reached a spend limit.

        - `BetaManagedAgentsGrepToolConfig object`

          Configuration for the grep tool.

          - `type: "grep"`

          - `enabled: boolean`

          - `name: "grep"`

          - `permission_policy: BetaManagedAgentsAlwaysAllowPolicy or BetaManagedAgentsAlwaysAskPolicy or BetaManagedAgentsAutoPolicy`

            Permission policy for tool execution.

            - `BetaManagedAgentsAlwaysAllowPolicy object`

              Tool calls are automatically approved without user confirmation.

            - `BetaManagedAgentsAlwaysAskPolicy object`

              Tool calls require user confirmation before execution.

            - `BetaManagedAgentsAutoPolicy object`

              The server decides each tool call individually: it judges, from the tool, its input, and the session content so far, whether the call is safe to execute or high-risk, and evaluates it to allow when judged safe and to deny when judged high-risk. A call the server cannot reach a judgement on evaluates to ask, or for some causes to deny, for example when the organization is out of credits or has reached a spend limit.

        - `BetaManagedAgentsWebFetchToolConfig object`

          Configuration for the web_fetch tool.

          - `type: "web_fetch"`

          - `enabled: boolean`

          - `name: "web_fetch"`

          - `permission_policy: BetaManagedAgentsAlwaysAllowPolicy or BetaManagedAgentsAlwaysAskPolicy or BetaManagedAgentsAutoPolicy`

            Permission policy for tool execution.

            - `BetaManagedAgentsAlwaysAllowPolicy object`

              Tool calls are automatically approved without user confirmation.

            - `BetaManagedAgentsAlwaysAskPolicy object`

              Tool calls require user confirmation before execution.

            - `BetaManagedAgentsAutoPolicy object`

              The server decides each tool call individually: it judges, from the tool, its input, and the session content so far, whether the call is safe to execute or high-risk, and evaluates it to allow when judged safe and to deny when judged high-risk. A call the server cannot reach a judgement on evaluates to ask, or for some causes to deny, for example when the organization is out of credits or has reached a spend limit.

          - `url_sources: BetaManagedAgentsWebFetchURLSources or null`

            Which sources contribute URLs the tool may fetch, always in the object form. Null when not set, which allows every source.

            - `client_tool_results: BetaManagedAgentsWebFetchURLSourceToolFilter or null`

              Which custom tools' results contribute URLs that may be fetched. Null when not set, which allows every custom tool's results.

              - `BetaManagedAgentsWebFetchURLSourceAll object`

                Every URL from this source may be fetched. This is the default.

                - `type: "all"`

              - `BetaManagedAgentsWebFetchURLSourceNone object`

                This source contributes no URLs that may be fetched.

                - `type: "none"`

              - `BetaManagedAgentsWebFetchURLSourceOnly object`

                Only the named tools' results contribute URLs that may be fetched.

                - `type: "only"`

                - `tools: array of BetaManagedAgentsWebFetchURLSourceToolReference`

                  The tools whose results contribute. Between 1 and 128 entries, each with a different name. An empty list is rejected; use "none" to allow no tool's results.

                  - `type: "tool_reference"`

                    Must be "tool_reference".

                  - `name: string`

                    Name of the tool. Compared exactly, so upper and lower case letters are different.

                    minLength: 1, maxLength: 128

              - `BetaManagedAgentsWebFetchURLSourceExcept object`

                Every tool's results contribute URLs that may be fetched, except the named tools' results.

                - `type: "except"`

                - `tools: array of BetaManagedAgentsWebFetchURLSourceToolReference`

                  The tools whose results do not contribute. Between 1 and 128 entries, each with a different name. An empty list is rejected; use "all" to leave out no tool's results.

                  - `type: "tool_reference"`

                    Must be "tool_reference".

                  - `name: string`

                    Name of the tool. Compared exactly, so upper and lower case letters are different.

                    minLength: 1, maxLength: 128

            - `server_tool_results: BetaManagedAgentsWebFetchURLSourceToolFilter or null`

              Which of the web_search and web_fetch tools' results contribute URLs that may be fetched. Null when not set, which allows both.

            - `user_input: BetaManagedAgentsWebFetchURLSourceUserInput or null`

              Whether URLs in the text of user messages may be fetched. Null when not set, which allows them.

              - `BetaManagedAgentsWebFetchURLSourceAll object`

                Every URL from this source may be fetched. This is the default.

              - `BetaManagedAgentsWebFetchURLSourceNone object`

                This source contributes no URLs that may be fetched.

          - `allowed_domains: optional array of string`

          - `blocked_domains: optional array of string`

          - `max_content_tokens: optional number or null`

            format: int32

        - `BetaManagedAgentsWebSearchToolConfig object`

          Configuration for the web_search tool.

          - `type: "web_search"`

          - `enabled: boolean`

          - `name: "web_search"`

          - `permission_policy: BetaManagedAgentsAlwaysAllowPolicy or BetaManagedAgentsAlwaysAskPolicy or BetaManagedAgentsAutoPolicy`

            Permission policy for tool execution.

            - `BetaManagedAgentsAlwaysAllowPolicy object`

              Tool calls are automatically approved without user confirmation.

            - `BetaManagedAgentsAlwaysAskPolicy object`

              Tool calls require user confirmation before execution.

            - `BetaManagedAgentsAutoPolicy object`

              The server decides each tool call individually: it judges, from the tool, its input, and the session content so far, whether the call is safe to execute or high-risk, and evaluates it to allow when judged safe and to deny when judged high-risk. A call the server cannot reach a judgement on evaluates to ask, or for some causes to deny, for example when the organization is out of credits or has reached a spend limit.

          - `allowed_domains: optional array of string`

          - `blocked_domains: optional array of string`

          - `user_location: optional BetaManagedAgentsUserLocation or null`

            Approximate user location for search result localization.

            - `type: "approximate"`

              Location precision. Only "approximate" is supported.

            - `city: optional string or null`

              City name.

              minLength: 1, maxLength: 255

            - `country: optional string or null`

              Two-letter ISO 3166-1 country code, uppercase.

              pattern: ^[A-Z]{2}$

            - `region: optional string or null`

              Region or state name.

              minLength: 1, maxLength: 255

            - `timezone: optional string or null`

              IANA timezone identifier, e.g. "America/Los_Angeles".

              minLength: 1, maxLength: 255

      - `default_config: BetaManagedAgentsAgentToolsetDefaultConfig`

        Resolved default configuration for agent tools.

        - `enabled: boolean`

        - `permission_policy: BetaManagedAgentsAlwaysAllowPolicy or BetaManagedAgentsAlwaysAskPolicy or BetaManagedAgentsAutoPolicy`

          Permission policy for tool execution.

          - `BetaManagedAgentsAlwaysAllowPolicy object`

            Tool calls are automatically approved without user confirmation.

          - `BetaManagedAgentsAlwaysAskPolicy object`

            Tool calls require user confirmation before execution.

          - `BetaManagedAgentsAutoPolicy object`

            The server decides each tool call individually: it judges, from the tool, its input, and the session content so far, whether the call is safe to execute or high-risk, and evaluates it to allow when judged safe and to deny when judged high-risk. A call the server cannot reach a judgement on evaluates to ask, or for some causes to deny, for example when the organization is out of credits or has reached a spend limit.

    - `BetaManagedAgentsMCPToolset object`

      - `type: "mcp_toolset"`

      - `configs: array of BetaManagedAgentsMCPToolConfig`

        - `enabled: boolean`

        - `name: string`

        - `permission_policy: BetaManagedAgentsAlwaysAllowPolicy or BetaManagedAgentsAlwaysAskPolicy or BetaManagedAgentsAutoPolicy`

          Permission policy for tool execution.

          - `BetaManagedAgentsAlwaysAllowPolicy object`

            Tool calls are automatically approved without user confirmation.

          - `BetaManagedAgentsAlwaysAskPolicy object`

            Tool calls require user confirmation before execution.

          - `BetaManagedAgentsAutoPolicy object`

            The server decides each tool call individually: it judges, from the tool, its input, and the session content so far, whether the call is safe to execute or high-risk, and evaluates it to allow when judged safe and to deny when judged high-risk. A call the server cannot reach a judgement on evaluates to ask, or for some causes to deny, for example when the organization is out of credits or has reached a spend limit.

      - `default_config: BetaManagedAgentsMCPToolsetDefaultConfig`

        Resolved default configuration for all tools from an MCP server.

        - `enabled: boolean`

        - `permission_policy: BetaManagedAgentsAlwaysAllowPolicy or BetaManagedAgentsAlwaysAskPolicy or BetaManagedAgentsAutoPolicy`

          Permission policy for tool execution.

          - `BetaManagedAgentsAlwaysAllowPolicy object`

            Tool calls are automatically approved without user confirmation.

          - `BetaManagedAgentsAlwaysAskPolicy object`

            Tool calls require user confirmation before execution.

          - `BetaManagedAgentsAutoPolicy object`

            The server decides each tool call individually: it judges, from the tool, its input, and the session content so far, whether the call is safe to execute or high-risk, and evaluates it to allow when judged safe and to deny when judged high-risk. A call the server cannot reach a judgement on evaluates to ask, or for some causes to deny, for example when the organization is out of credits or has reached a spend limit.

      - `mcp_server_name: string`

    - `BetaManagedAgentsCustomTool object`

      A custom tool as returned in API responses.

      - `type: "custom"`

      - `description: string`

      - `input_schema: BetaManagedAgentsCustomToolInputSchema`

        JSON Schema for custom tool input parameters.

        - `type: "object"`

        - `properties: optional map[unknown] or null`

        - `required: optional array of string or null`

      - `name: string`

      - `permission_policy: optional BetaManagedAgentsAlwaysAllowPolicy or BetaManagedAgentsAlwaysAskPolicy or BetaManagedAgentsAutoPolicy`

        Permission policy for this tool. Can be absent when none was set, which means always_allow.

        - `BetaManagedAgentsAlwaysAllowPolicy object`

          Tool calls are automatically approved without user confirmation.

        - `BetaManagedAgentsAlwaysAskPolicy object`

          Tool calls require user confirmation before execution.

        - `BetaManagedAgentsAutoPolicy object`

          The server decides each tool call individually: it judges, from the tool, its input, and the session content so far, whether the call is safe to execute or high-risk, and evaluates it to allow when judged safe and to deny when judged high-risk. A call the server cannot reach a judgement on evaluates to ask, or for some causes to deny, for example when the organization is out of credits or has reached a spend limit.

    - `BetaManagedAgentsMemoryToolset20261030 object`

      The memory toolset of an agent, with every default filled in.

      - `type: "memory_toolset_20261030"`

      - `configs: array of BetaManagedAgentsMemoryToolConfig`

        The entries the request sent, in its order. Empty if it sent none.

        - `type: BetaManagedAgentsMemoryToolName`

          The same value as `name`.

          - `"memory_list"`

          - `"memory_read"`

          - `"memory_search"`

          - `"memory_write"`

          - `"memory_str_replace"`

          - `"memory_append"`

          - `"memory_delete"`

        - `enabled: boolean`

        - `name: BetaManagedAgentsMemoryToolName`

          Memory tool identifier. `memory_list`, `memory_read` and `memory_search` read. `memory_write`, `memory_str_replace`, `memory_append` and `memory_delete` write.

        - `permission_policy: BetaManagedAgentsAlwaysAllowPolicy or BetaManagedAgentsAlwaysAskPolicy or BetaManagedAgentsAutoPolicy`

          Permission policy for tool execution.

          - `BetaManagedAgentsAlwaysAllowPolicy object`

            Tool calls are automatically approved without user confirmation.

          - `BetaManagedAgentsAlwaysAskPolicy object`

            Tool calls require user confirmation before execution.

          - `BetaManagedAgentsAutoPolicy object`

            The server decides each tool call individually: it judges, from the tool, its input, and the session content so far, whether the call is safe to execute or high-risk, and evaluates it to allow when judged safe and to deny when judged high-risk. A call the server cannot reach a judgement on evaluates to ask, or for some causes to deny, for example when the organization is out of credits or has reached a spend limit.

      - `default_config: BetaManagedAgentsAgentToolsetDefaultConfig`

        Resolved default configuration for agent tools.

  - `updated_at: string`

    When this version was written.

    format: date-time

  - `version: number`

    The agent's current version. Starts at 1 and increments when an update changes the agent.

    format: int32

  - `execution_identity: optional BetaManagedAgentsBedrockExecutionIdentity or null`

    The IAM role that a session of this agent can take when its create-session request names no role (see the text of `execution_identity` on create session), as an object: `{"type": "aws_role", "role_arn": "<role ARN>"}`. This field does not limit the roles of the agent's sessions: a create-session request can name another role. It is not the execution role of the session's sandbox. This field is null only for an agent that was stored with no role, which no request can create.

    - `BetaManagedAgentsAWSRoleExecutionIdentity object`

      An AWS IAM role principal as returned in API responses.

      - `type: "aws_role"`

      - `role_arn: string`

        The IAM role's ARN.

### Example

```bash
curl https://bedrock.$AWS_REGION.amazonaws.com/anthropic/v1/agents \
    -H 'Content-Type: application/json' \
    -H 'anthropic-version: 2026-10-21' \
    -H 'anthropic-beta: managed-agents-2026-04-01' \
    --aws-sigv4 "aws:amz:$AWS_REGION:bedrock" \
    --user "$AWS_ACCESS_KEY_ID:$AWS_SECRET_ACCESS_KEY" \
    -H "x-amz-security-token: $AWS_SESSION_TOKEN" \
    -d '{
          "execution_identity": {
            "role_arn": "arn:aws:iam::111122223333:role/ExampleAgentRole",
            "type": "aws_role"
          },
          "model": "us.anthropic.claude-sonnet-5-5",
          "name": "My First Agent",
          "description": "A general-purpose starter agent.",
          "metadata": {
            "foo": "bar"
          },
          "skills": [
            {
              "path": "/workspace/skills",
              "type": "sandbox_path"
            }
          ],
          "system": "You are a general-purpose agent that can research, write code, run commands, and use connected tools to complete the user'\''s task end to end.",
          "tools": [
            {
              "type": "agent_toolset_20260401"
            }
          ]
        }'
```

#### Response (200)

```json
{
  "id": "agent_011CZkYpogX7uDKUyvBTophP",
  "archived_at": null,
  "created_at": "2026-03-15T10:00:00Z",
  "created_by": {
    "arn": "arn:aws:iam::111122223333:role/ExampleRole",
    "role_id": "AROAEXAMPLEID",
    "type": "role_actor"
  },
  "description": "A general-purpose starter agent.",
  "mcp_servers": [
    {
      "gateway_arn": "arn:aws:bedrock-agentcore:us-east-1:111122223333:gateway/example-gateway-a1b2c3d4e5",
      "name": "example-mcp",
      "type": "aws_agentcore_gateway"
    }
  ],
  "metadata": {
    "foo": "bar"
  },
  "model": {
    "id": "us.anthropic.claude-sonnet-5-5",
    "effort": {
      "type": "low"
    },
    "inference_geo": "inference_geo",
    "speed": "standard"
  },
  "multiagent": null,
  "name": "My First Agent",
  "resource_arn": null,
  "skills": [
    {
      "path": "/workspace/skills",
      "type": "sandbox_path"
    }
  ],
  "system": "You are a general-purpose agent that can research, write code, run commands, and use connected tools to complete the user's task end to end.",
  "tools": [
    {
      "configs": [],
      "default_config": {
        "enabled": true,
        "permission_policy": {
          "type": "always_ask"
        }
      },
      "type": "agent_toolset_20260401"
    },
    {
      "configs": [],
      "default_config": {
        "enabled": true,
        "permission_policy": {
          "type": "always_ask"
        }
      },
      "mcp_server_name": "example-mcp",
      "type": "mcp_toolset"
    }
  ],
  "type": "agent",
  "updated_at": "2026-03-15T10:00:00Z",
  "version": 1,
  "execution_identity": {
    "role_arn": "arn:aws:iam::111122223333:role/ExampleAgentRole",
    "type": "aws_role"
  }
}
```

## List Agents

**GET** `/anthropic/v1/agents`

List Agents

### Query parameters

- `"created_at[gte]": optional string`

  Return agents created at or after this time (inclusive).

  format: date-time

- `"created_at[lte]": optional string`

  Return agents created at or before this time (inclusive).

  format: date-time

- `include_archived: optional boolean`

  Include archived agents in results. Defaults to false.

- `limit: optional number`

  Maximum results per page. Default 20, maximum 100.

  format: int32, maximum: 100

- `page: optional string`

  Opaque pagination cursor from a previous response.

### Headers

- `"anthropic-version": optional string`

  The version of the Claude API you want to use.

  Read more about versioning and our version history [here](https://platform.claude.com/docs/en/api/versioning?sdk=http).

- `"anthropic-beta": optional array of AnthropicBeta`

  This endpoint is in beta: requests must send `managed-agents-2026-04-01` in this header.

  - `string`

  - `"computer-use-2024-10-22"`

  - `"computer-use-2025-01-24"`

  - `"output-128k-2025-02-19"`

  - `"mcp-client-2025-04-04"`

  - `"mcp-client-2025-11-20"`

  - `"dev-full-thinking-2025-05-14"`

  - `"interleaved-thinking-2025-05-14"`

  - `"code-execution-2025-05-22"`

  - `"context-1m-2025-08-07"`

  - `"context-management-2025-06-27"`

  - `"model-context-window-exceeded-2025-08-26"`

  - `"fast-mode-2026-02-01"`

  - `"output-300k-2026-03-24"`

  - `"user-profiles-2026-03-24"`

  - `"user-profiles-2026-08-18"`

  - `"user-profiles-2026-09-04"`

  - `"advisor-tool-2026-03-01"`

  - `"managed-agents-2026-04-01"`

  - `"dreaming-2026-04-21"`

  - `"thinking-token-count-2026-05-13"`

  - `"server-side-fallback-2026-06-01"`

  - `"server-side-fallback-2026-07-01"`

  - `"fallback-credit-2026-06-01"`

  - `"fallback-credit-2026-07-01"`

  - `"agent-memory-2026-07-22"`

  - `"mid-conversation-tool-changes-2026-07-01"`

  - `"compact-2026-01-12"`

  - `"computer-use-2025-11-24"`

  - `"mcp-tunnels-2026-06-22"`

  - `"structured-outputs-2025-11-13"`

  - `"task-budgets-2026-03-13"`

  - `"thinking-display-updates-2026-08-18"`

  - `"mid-conversation-output-config-2026-07-01"`

  - `"thinking-binding-controls-2026-08-01"`

  - `"mid-conversation-system-clear-at-2026-08-21"`

  - `"compact-2026-09-04"`

  - `"inline-tools-2026-09-15"`

  - `"mcp-client-2026-09-15"`

  - `"ce-plugins-2026-09-01"`

  - `"spend-limit-reads-2026-09-26"`

  - `"telemetry-destinations-2026-08-11"`

  - `"webhooks-2026-10-07"`

  - `"admin-user-sign-out-2026-10-08"`

  - `"message-threads-2026-08-12"`

  - `"analytics-usage-cost-2026-08-24"`

  - `"experimental-claude-tag-2026-10-21"`

  - `"admin-ip-allowlist-2026-10-22"`

  - `"ce-claude-code-managed-settings-2026-10-06"`

  - `"ce-connectors-2026-09-16"`

  - `"ce-project-tags-2026-10-09"`

  - `"efs-2026-10-01"`

  - `"google-managed-data-controls-2026-09-01"`

  - `"mcp-client-2026-11-21"`

  - `"platform-efs-attestation-2026-11-05"`

  - `"resumption-2026-10-08"`

  - `"thinking-display-titles-2026-12-01"`

  - `"user-profiles-billing-2026-10-01"`

### Returns

- `data: array of BetaManagedAgentsBedrockAgentListItem`

  List of agents.

  - `type: "agent"`

  - `id: string`

    Unique identifier of the agent.

    pattern: ^agent_(local_)?01[1-9A-HJ-NP-Za-km-z]{22}$

  - `archived_at: string or null`

    When the agent was archived. Null if not archived.

    format: date-time

  - `created_at: string`

    When version 1 was created. The same on every version.

    format: date-time

  - `model: BetaManagedAgentsBedrockAgentListItemModel`

    Model the agent uses. A list returns only the model's `id`.

    - `id: BetaManagedAgentsModel`

      The model that will power your agent.

      See [models](https://docs.anthropic.com/en/docs/models-overview) for additional details and options.

      - `"claude-opus-5-6"`

        Powerful intelligence for coding, knowledge work, and long-running agents

      - `"claude-sonnet-5-6"`

        Efficient model for coding and agents

      - `"claude-fable-5-2"`

        Built for the most ambitious work in coding, enterprise workflows, and the sciences

      - `"claude-haiku-5-5"`

        Fastest model for high-volume, real-time tasks

      - `"claude-sonnet-5-5"`

        Efficient model for coding and agents

      - `"claude-opus-5-5"`

        Powerful intelligence for coding, knowledge work, and long-running agents

      - `"claude-fable-5-1"`

        Frontier intelligence for ambitious tasks across coding, scientific discovery, and enterprise workflows

      - `"claude-sonnet-5"`

        Efficient model for coding and agents

      - `"claude-fable-5"`

        Next generation of intelligence for the hardest knowledge work and coding problems

      - `"claude-opus-5"`

        Powerful intelligence for long-running agents and coding

      - `"claude-opus-4-8"`

        Powerful intelligence for long-running agents and coding

      - `"claude-opus-4-7"`

        Powerful intelligence for long-running agents and coding

      - `"claude-opus-4-6"`

        Powerful intelligence for long-running agents and coding

      - `"claude-sonnet-4-6"`

        Best combination of speed and intelligence

      - `"claude-haiku-4-5"`

      - `"claude-haiku-4-5-20251001"`

      - `"claude-opus-4-5"`

        **Deprecated**: Will reach end-of-life on January 22, 2027. Please migrate to claude-opus-5-5. Visit https://docs.anthropic.com/en/docs/resources/model-deprecations for more information.

        Powerful intelligence for long-running agents and coding

      - `"claude-opus-4-5-20251101"`

        **Deprecated**: Will reach end-of-life on January 22, 2027. Please migrate to claude-opus-5-5. Visit https://docs.anthropic.com/en/docs/resources/model-deprecations for more information.

        Powerful intelligence for long-running agents and coding

      - `string`

  - `name: string`

    Human-readable name of the agent.

  - `resource_arn: string or null`

    ARN of the agent itself, not of an IAM role. It never changes. Null for an agent that was created without one.

    maxLength: 512

  - `updated_at: string`

    When this version was written.

    format: date-time

  - `version: number`

    The version of the agent that this item shows. In the list of agents, it is the agent's current version. In the list of an agent's versions, each item shows a different version. Starts at 1 and increments when an update changes the agent.

    format: int32

- `next_page: optional string or null`

  Opaque cursor for the next page. Null or omitted when there are no more results.

  pattern: ^page_[A-Za-z0-9_-]+$

### Example

```bash
curl https://bedrock.$AWS_REGION.amazonaws.com/anthropic/v1/agents \
    -H 'anthropic-version: 2026-10-21' \
    -H 'anthropic-beta: managed-agents-2026-04-01' \
    --aws-sigv4 "aws:amz:$AWS_REGION:bedrock" \
    --user "$AWS_ACCESS_KEY_ID:$AWS_SECRET_ACCESS_KEY" \
    -H "x-amz-security-token: $AWS_SESSION_TOKEN"
```

#### Response (200)

```json
{
  "data": [
    {
      "id": "agent_011CZkYpogX7uDKUyvBTophP",
      "archived_at": null,
      "created_at": "2026-03-15T10:00:00Z",
      "model": {
        "id": "us.anthropic.claude-sonnet-5-5"
      },
      "name": "My First Agent",
      "resource_arn": null,
      "type": "agent",
      "updated_at": "2026-03-15T10:00:00Z",
      "version": 1
    }
  ],
  "next_page": "page_N"
}
```

## Get Agent

**GET** `/anthropic/v1/agents/{agent_id}`

Get Agent

### Path parameters

- `agent_id: string`

  Unique identifier of the agent to retrieve.

### Query parameters

- `version: optional number`

  Agent version. Omit for the most recent version. Must be at least 1 if specified.

  format: int32

### Headers

- `"anthropic-version": optional string`

  The version of the Claude API you want to use.

  Read more about versioning and our version history [here](https://platform.claude.com/docs/en/api/versioning?sdk=http).

- `"anthropic-beta": optional array of AnthropicBeta`

  This endpoint is in beta: requests must send `managed-agents-2026-04-01` in this header.

  - `string`

  - `"computer-use-2024-10-22"`

  - `"computer-use-2025-01-24"`

  - `"output-128k-2025-02-19"`

  - `"mcp-client-2025-04-04"`

  - `"mcp-client-2025-11-20"`

  - `"dev-full-thinking-2025-05-14"`

  - `"interleaved-thinking-2025-05-14"`

  - `"code-execution-2025-05-22"`

  - `"context-1m-2025-08-07"`

  - `"context-management-2025-06-27"`

  - `"model-context-window-exceeded-2025-08-26"`

  - `"fast-mode-2026-02-01"`

  - `"output-300k-2026-03-24"`

  - `"user-profiles-2026-03-24"`

  - `"user-profiles-2026-08-18"`

  - `"user-profiles-2026-09-04"`

  - `"advisor-tool-2026-03-01"`

  - `"managed-agents-2026-04-01"`

  - `"dreaming-2026-04-21"`

  - `"thinking-token-count-2026-05-13"`

  - `"server-side-fallback-2026-06-01"`

  - `"server-side-fallback-2026-07-01"`

  - `"fallback-credit-2026-06-01"`

  - `"fallback-credit-2026-07-01"`

  - `"agent-memory-2026-07-22"`

  - `"mid-conversation-tool-changes-2026-07-01"`

  - `"compact-2026-01-12"`

  - `"computer-use-2025-11-24"`

  - `"mcp-tunnels-2026-06-22"`

  - `"structured-outputs-2025-11-13"`

  - `"task-budgets-2026-03-13"`

  - `"thinking-display-updates-2026-08-18"`

  - `"mid-conversation-output-config-2026-07-01"`

  - `"thinking-binding-controls-2026-08-01"`

  - `"mid-conversation-system-clear-at-2026-08-21"`

  - `"compact-2026-09-04"`

  - `"inline-tools-2026-09-15"`

  - `"mcp-client-2026-09-15"`

  - `"ce-plugins-2026-09-01"`

  - `"spend-limit-reads-2026-09-26"`

  - `"telemetry-destinations-2026-08-11"`

  - `"webhooks-2026-10-07"`

  - `"admin-user-sign-out-2026-10-08"`

  - `"message-threads-2026-08-12"`

  - `"analytics-usage-cost-2026-08-24"`

  - `"experimental-claude-tag-2026-10-21"`

  - `"admin-ip-allowlist-2026-10-22"`

  - `"ce-claude-code-managed-settings-2026-10-06"`

  - `"ce-connectors-2026-09-16"`

  - `"ce-project-tags-2026-10-09"`

  - `"efs-2026-10-01"`

  - `"google-managed-data-controls-2026-09-01"`

  - `"mcp-client-2026-11-21"`

  - `"platform-efs-attestation-2026-11-05"`

  - `"resumption-2026-10-08"`

  - `"thinking-display-titles-2026-12-01"`

  - `"user-profiles-billing-2026-10-01"`

### Returns

- `BetaManagedAgentsBedrockAgent object`

  A Managed Agents `agent` on Amazon Bedrock.

  - `type: "agent"`

  - `id: string`

    Unique identifier of the agent.

    pattern: ^agent_(local_)?01[1-9A-HJ-NP-Za-km-z]{22}$

  - `archived_at: string or null`

    When the agent was archived. Null if not archived.

    format: date-time

  - `created_at: string`

    When version 1 was created. The same on every version.

    format: date-time

  - `created_by: BetaManagedAgentsCallerIdentity or null`

    The caller that created the agent. The same on every version. Null when no creator was recorded.

    - `BetaManagedAgentsPersonActor object`

      A person who signed in through an identity provider.

      - `type: "person_actor"`

      - `issuer: string`

        The person's identity provider.

        maxLength: 512

      - `subject: string`

        The person's subject at that identity provider.

        maxLength: 1024

    - `BetaManagedAgentsRoleActor object`

      An IAM role.

      - `type: "role_actor"`

      - `arn: string`

        The IAM role's ARN.

        maxLength: 768

      - `role_id: string`

        The IAM role's unique ID.

        maxLength: 128

    - `BetaManagedAgentsIAMUserActor object`

      An IAM user.

      - `type: "iam_user_actor"`

      - `arn: string`

        The IAM user's ARN at the time of the request. Renaming the user changes its ARN and not its ID.

        maxLength: 768

      - `iam_user_id: string`

        The IAM user's unique ID.

        maxLength: 128

    - `BetaManagedAgentsRootUserActor object`

      The root user of an AWS account.

      - `type: "root_user_actor"`

      - `arn: string`

        The root user's ARN.

        maxLength: 768

  - `description: string or null`

    Description of what the agent does. Null until set.

  - `mcp_servers: array of BetaManagedAgentsGatewayMCPServer`

    MCP servers the agent connects to.

    - `BetaManagedAgentsAWSAgentCoreGatewayMCPServer object`

      MCP server connection through an Amazon Bedrock AgentCore gateway as returned in API responses.

      - `type: "aws_agentcore_gateway"`

      - `gateway_arn: string`

        ARN of the gateway.

      - `name: string`

        Unique name of this server, referenced by mcp_toolset configurations.

  - `metadata: map[string]`

    Arbitrary key-value metadata.

  - `model: BetaManagedAgentsModelConfig`

    Model the agent uses.

    - `id: BetaManagedAgentsModel`

      The model that will power your agent.

      See [models](https://docs.anthropic.com/en/docs/models-overview) for additional details and options.

      - `"claude-opus-5-6"`

        Powerful intelligence for coding, knowledge work, and long-running agents

      - `"claude-sonnet-5-6"`

        Efficient model for coding and agents

      - `"claude-fable-5-2"`

        Built for the most ambitious work in coding, enterprise workflows, and the sciences

      - `"claude-haiku-5-5"`

        Fastest model for high-volume, real-time tasks

      - `"claude-sonnet-5-5"`

        Efficient model for coding and agents

      - `"claude-opus-5-5"`

        Powerful intelligence for coding, knowledge work, and long-running agents

      - `"claude-fable-5-1"`

        Frontier intelligence for ambitious tasks across coding, scientific discovery, and enterprise workflows

      - `"claude-sonnet-5"`

        Efficient model for coding and agents

      - `"claude-fable-5"`

        Next generation of intelligence for the hardest knowledge work and coding problems

      - `"claude-opus-5"`

        Powerful intelligence for long-running agents and coding

      - `"claude-opus-4-8"`

        Powerful intelligence for long-running agents and coding

      - `"claude-opus-4-7"`

        Powerful intelligence for long-running agents and coding

      - `"claude-opus-4-6"`

        Powerful intelligence for long-running agents and coding

      - `"claude-sonnet-4-6"`

        Best combination of speed and intelligence

      - `"claude-haiku-4-5"`

      - `"claude-haiku-4-5-20251001"`

      - `"claude-opus-4-5"`

        **Deprecated**: Will reach end-of-life on January 22, 2027. Please migrate to claude-opus-5-5. Visit https://docs.anthropic.com/en/docs/resources/model-deprecations for more information.

        Powerful intelligence for long-running agents and coding

      - `"claude-opus-4-5-20251101"`

        **Deprecated**: Will reach end-of-life on January 22, 2027. Please migrate to claude-opus-5-5. Visit https://docs.anthropic.com/en/docs/resources/model-deprecations for more information.

        Powerful intelligence for long-running agents and coding

      - `string`

    - `effort: optional BetaManagedAgentsEffortLow or BetaManagedAgentsEffortMedium or BetaManagedAgentsEffortHigh or 2 more`

      How hard Claude works on each inference call. One of `low`, `medium`, `high`, `xhigh`, `max`. Always present; resolved to the per-model default at save time when not supplied.

      - `BetaManagedAgentsEffortLow object`

        Low effort. Favors latency over reasoning depth.

        - `type: "low"`

      - `BetaManagedAgentsEffortMedium object`

        Medium effort. Balances latency and reasoning depth.

        - `type: "medium"`

      - `BetaManagedAgentsEffortHigh object`

        High effort. Favors reasoning depth.

        - `type: "high"`

      - `BetaManagedAgentsEffortXHigh object`

        Extra-high effort. Not all models accept this level.

        - `type: "xhigh"`

      - `BetaManagedAgentsEffortMax object`

        Maximum effort. Favors reasoning depth over latency.

        - `type: "max"`

    - `inference_geo: optional string`

      Geographic region for model inference. When unset, requests fall through to the workspace's default_inference_geo.

    - `speed: optional "standard" or "fast"`

      Inference speed mode. `fast` provides significantly faster output token generation at premium pricing. Defaults to `standard`. Not all models support `fast`; invalid combinations are rejected at create time.

      - `"standard"`

      - `"fast"`

  - `multiagent: BetaManagedAgentsBedrockMultiagent or null`

    Multiagent orchestration configuration. Null when the agent is single-threaded.

    - `BetaManagedAgentsBedrockMultiagentCoordinator object`

      Resolved coordinator topology with a concrete agent roster.

      - `type: "coordinator"`

      - `agents: array of BetaManagedAgentsBedrockMultiagentRosterEntry`

        Agents the coordinator may spawn as session threads, each resolved to a specific version.

        - `BetaManagedAgentsAgentReference object`

          A resolved agent reference with a concrete version.

          - `type: "agent"`

          - `id: string`

          - `version: number`

            format: int32

  - `name: string`

    Human-readable name of the agent.

  - `resource_arn: string or null`

    ARN of the agent itself, not of an IAM role. It never changes. Null for an agent that was created without one.

    maxLength: 512

  - `skills: array of BetaManagedAgentsSandboxSkill`

    Folders of skills available to the agent.

    - `BetaManagedAgentsSandboxPathSkill object`

      A folder in the session's sandbox that contains skills, as returned in API responses.

      - `type: "sandbox_path"`

      - `path: string`

        Absolute path of the folder.

    - `BetaManagedAgentsS3MountSkill object`

      An S3 folder that contains skills, as returned in API responses.

      - `type: "s3_mount"`

      - `mount_path: string`

        Where the folder is mounted in the sandbox.

      - `region: string`

        AWS Region of the bucket.

      - `s3_uri: string`

        The S3 folder, with exactly one trailing `/`. `{session_id}` is returned as written.

  - `system: string or null`

    System prompt. Null until set.

  - `tools: array of BetaManagedAgentsBedrockAgentTool`

    Tool configurations available to the agent, with every default filled in.

    - `BetaManagedAgentsAgentToolset20260401 object`

      - `type: "agent_toolset_20260401"`

      - `configs: array of BetaManagedAgentsAgentToolConfig`

        - `BetaManagedAgentsBashToolConfig object`

          Configuration for the bash tool.

          - `type: "bash"`

          - `enabled: boolean`

          - `name: "bash"`

          - `permission_policy: BetaManagedAgentsAlwaysAllowPolicy or BetaManagedAgentsAlwaysAskPolicy or BetaManagedAgentsAutoPolicy`

            Permission policy for tool execution.

            - `BetaManagedAgentsAlwaysAllowPolicy object`

              Tool calls are automatically approved without user confirmation.

              - `type: "always_allow"`

            - `BetaManagedAgentsAlwaysAskPolicy object`

              Tool calls require user confirmation before execution.

              - `type: "always_ask"`

            - `BetaManagedAgentsAutoPolicy object`

              The server decides each tool call individually: it judges, from the tool, its input, and the session content so far, whether the call is safe to execute or high-risk, and evaluates it to allow when judged safe and to deny when judged high-risk. A call the server cannot reach a judgement on evaluates to ask, or for some causes to deny, for example when the organization is out of credits or has reached a spend limit.

              - `type: "auto"`

        - `BetaManagedAgentsEditToolConfig object`

          Configuration for the edit tool.

          - `type: "edit"`

          - `enabled: boolean`

          - `name: "edit"`

          - `permission_policy: BetaManagedAgentsAlwaysAllowPolicy or BetaManagedAgentsAlwaysAskPolicy or BetaManagedAgentsAutoPolicy`

            Permission policy for tool execution.

            - `BetaManagedAgentsAlwaysAllowPolicy object`

              Tool calls are automatically approved without user confirmation.

            - `BetaManagedAgentsAlwaysAskPolicy object`

              Tool calls require user confirmation before execution.

            - `BetaManagedAgentsAutoPolicy object`

              The server decides each tool call individually: it judges, from the tool, its input, and the session content so far, whether the call is safe to execute or high-risk, and evaluates it to allow when judged safe and to deny when judged high-risk. A call the server cannot reach a judgement on evaluates to ask, or for some causes to deny, for example when the organization is out of credits or has reached a spend limit.

        - `BetaManagedAgentsReadToolConfig object`

          Configuration for the read tool.

          - `type: "read"`

          - `enabled: boolean`

          - `name: "read"`

          - `permission_policy: BetaManagedAgentsAlwaysAllowPolicy or BetaManagedAgentsAlwaysAskPolicy or BetaManagedAgentsAutoPolicy`

            Permission policy for tool execution.

            - `BetaManagedAgentsAlwaysAllowPolicy object`

              Tool calls are automatically approved without user confirmation.

            - `BetaManagedAgentsAlwaysAskPolicy object`

              Tool calls require user confirmation before execution.

            - `BetaManagedAgentsAutoPolicy object`

              The server decides each tool call individually: it judges, from the tool, its input, and the session content so far, whether the call is safe to execute or high-risk, and evaluates it to allow when judged safe and to deny when judged high-risk. A call the server cannot reach a judgement on evaluates to ask, or for some causes to deny, for example when the organization is out of credits or has reached a spend limit.

        - `BetaManagedAgentsWriteToolConfig object`

          Configuration for the write tool.

          - `type: "write"`

          - `enabled: boolean`

          - `name: "write"`

          - `permission_policy: BetaManagedAgentsAlwaysAllowPolicy or BetaManagedAgentsAlwaysAskPolicy or BetaManagedAgentsAutoPolicy`

            Permission policy for tool execution.

            - `BetaManagedAgentsAlwaysAllowPolicy object`

              Tool calls are automatically approved without user confirmation.

            - `BetaManagedAgentsAlwaysAskPolicy object`

              Tool calls require user confirmation before execution.

            - `BetaManagedAgentsAutoPolicy object`

              The server decides each tool call individually: it judges, from the tool, its input, and the session content so far, whether the call is safe to execute or high-risk, and evaluates it to allow when judged safe and to deny when judged high-risk. A call the server cannot reach a judgement on evaluates to ask, or for some causes to deny, for example when the organization is out of credits or has reached a spend limit.

        - `BetaManagedAgentsGlobToolConfig object`

          Configuration for the glob tool.

          - `type: "glob"`

          - `enabled: boolean`

          - `name: "glob"`

          - `permission_policy: BetaManagedAgentsAlwaysAllowPolicy or BetaManagedAgentsAlwaysAskPolicy or BetaManagedAgentsAutoPolicy`

            Permission policy for tool execution.

            - `BetaManagedAgentsAlwaysAllowPolicy object`

              Tool calls are automatically approved without user confirmation.

            - `BetaManagedAgentsAlwaysAskPolicy object`

              Tool calls require user confirmation before execution.

            - `BetaManagedAgentsAutoPolicy object`

              The server decides each tool call individually: it judges, from the tool, its input, and the session content so far, whether the call is safe to execute or high-risk, and evaluates it to allow when judged safe and to deny when judged high-risk. A call the server cannot reach a judgement on evaluates to ask, or for some causes to deny, for example when the organization is out of credits or has reached a spend limit.

        - `BetaManagedAgentsGrepToolConfig object`

          Configuration for the grep tool.

          - `type: "grep"`

          - `enabled: boolean`

          - `name: "grep"`

          - `permission_policy: BetaManagedAgentsAlwaysAllowPolicy or BetaManagedAgentsAlwaysAskPolicy or BetaManagedAgentsAutoPolicy`

            Permission policy for tool execution.

            - `BetaManagedAgentsAlwaysAllowPolicy object`

              Tool calls are automatically approved without user confirmation.

            - `BetaManagedAgentsAlwaysAskPolicy object`

              Tool calls require user confirmation before execution.

            - `BetaManagedAgentsAutoPolicy object`

              The server decides each tool call individually: it judges, from the tool, its input, and the session content so far, whether the call is safe to execute or high-risk, and evaluates it to allow when judged safe and to deny when judged high-risk. A call the server cannot reach a judgement on evaluates to ask, or for some causes to deny, for example when the organization is out of credits or has reached a spend limit.

        - `BetaManagedAgentsWebFetchToolConfig object`

          Configuration for the web_fetch tool.

          - `type: "web_fetch"`

          - `enabled: boolean`

          - `name: "web_fetch"`

          - `permission_policy: BetaManagedAgentsAlwaysAllowPolicy or BetaManagedAgentsAlwaysAskPolicy or BetaManagedAgentsAutoPolicy`

            Permission policy for tool execution.

            - `BetaManagedAgentsAlwaysAllowPolicy object`

              Tool calls are automatically approved without user confirmation.

            - `BetaManagedAgentsAlwaysAskPolicy object`

              Tool calls require user confirmation before execution.

            - `BetaManagedAgentsAutoPolicy object`

              The server decides each tool call individually: it judges, from the tool, its input, and the session content so far, whether the call is safe to execute or high-risk, and evaluates it to allow when judged safe and to deny when judged high-risk. A call the server cannot reach a judgement on evaluates to ask, or for some causes to deny, for example when the organization is out of credits or has reached a spend limit.

          - `url_sources: BetaManagedAgentsWebFetchURLSources or null`

            Which sources contribute URLs the tool may fetch, always in the object form. Null when not set, which allows every source.

            - `client_tool_results: BetaManagedAgentsWebFetchURLSourceToolFilter or null`

              Which custom tools' results contribute URLs that may be fetched. Null when not set, which allows every custom tool's results.

              - `BetaManagedAgentsWebFetchURLSourceAll object`

                Every URL from this source may be fetched. This is the default.

                - `type: "all"`

              - `BetaManagedAgentsWebFetchURLSourceNone object`

                This source contributes no URLs that may be fetched.

                - `type: "none"`

              - `BetaManagedAgentsWebFetchURLSourceOnly object`

                Only the named tools' results contribute URLs that may be fetched.

                - `type: "only"`

                - `tools: array of BetaManagedAgentsWebFetchURLSourceToolReference`

                  The tools whose results contribute. Between 1 and 128 entries, each with a different name. An empty list is rejected; use "none" to allow no tool's results.

                  - `type: "tool_reference"`

                    Must be "tool_reference".

                  - `name: string`

                    Name of the tool. Compared exactly, so upper and lower case letters are different.

                    minLength: 1, maxLength: 128

              - `BetaManagedAgentsWebFetchURLSourceExcept object`

                Every tool's results contribute URLs that may be fetched, except the named tools' results.

                - `type: "except"`

                - `tools: array of BetaManagedAgentsWebFetchURLSourceToolReference`

                  The tools whose results do not contribute. Between 1 and 128 entries, each with a different name. An empty list is rejected; use "all" to leave out no tool's results.

                  - `type: "tool_reference"`

                    Must be "tool_reference".

                  - `name: string`

                    Name of the tool. Compared exactly, so upper and lower case letters are different.

                    minLength: 1, maxLength: 128

            - `server_tool_results: BetaManagedAgentsWebFetchURLSourceToolFilter or null`

              Which of the web_search and web_fetch tools' results contribute URLs that may be fetched. Null when not set, which allows both.

            - `user_input: BetaManagedAgentsWebFetchURLSourceUserInput or null`

              Whether URLs in the text of user messages may be fetched. Null when not set, which allows them.

              - `BetaManagedAgentsWebFetchURLSourceAll object`

                Every URL from this source may be fetched. This is the default.

              - `BetaManagedAgentsWebFetchURLSourceNone object`

                This source contributes no URLs that may be fetched.

          - `allowed_domains: optional array of string`

          - `blocked_domains: optional array of string`

          - `max_content_tokens: optional number or null`

            format: int32

        - `BetaManagedAgentsWebSearchToolConfig object`

          Configuration for the web_search tool.

          - `type: "web_search"`

          - `enabled: boolean`

          - `name: "web_search"`

          - `permission_policy: BetaManagedAgentsAlwaysAllowPolicy or BetaManagedAgentsAlwaysAskPolicy or BetaManagedAgentsAutoPolicy`

            Permission policy for tool execution.

            - `BetaManagedAgentsAlwaysAllowPolicy object`

              Tool calls are automatically approved without user confirmation.

            - `BetaManagedAgentsAlwaysAskPolicy object`

              Tool calls require user confirmation before execution.

            - `BetaManagedAgentsAutoPolicy object`

              The server decides each tool call individually: it judges, from the tool, its input, and the session content so far, whether the call is safe to execute or high-risk, and evaluates it to allow when judged safe and to deny when judged high-risk. A call the server cannot reach a judgement on evaluates to ask, or for some causes to deny, for example when the organization is out of credits or has reached a spend limit.

          - `allowed_domains: optional array of string`

          - `blocked_domains: optional array of string`

          - `user_location: optional BetaManagedAgentsUserLocation or null`

            Approximate user location for search result localization.

            - `type: "approximate"`

              Location precision. Only "approximate" is supported.

            - `city: optional string or null`

              City name.

              minLength: 1, maxLength: 255

            - `country: optional string or null`

              Two-letter ISO 3166-1 country code, uppercase.

              pattern: ^[A-Z]{2}$

            - `region: optional string or null`

              Region or state name.

              minLength: 1, maxLength: 255

            - `timezone: optional string or null`

              IANA timezone identifier, e.g. "America/Los_Angeles".

              minLength: 1, maxLength: 255

      - `default_config: BetaManagedAgentsAgentToolsetDefaultConfig`

        Resolved default configuration for agent tools.

        - `enabled: boolean`

        - `permission_policy: BetaManagedAgentsAlwaysAllowPolicy or BetaManagedAgentsAlwaysAskPolicy or BetaManagedAgentsAutoPolicy`

          Permission policy for tool execution.

          - `BetaManagedAgentsAlwaysAllowPolicy object`

            Tool calls are automatically approved without user confirmation.

          - `BetaManagedAgentsAlwaysAskPolicy object`

            Tool calls require user confirmation before execution.

          - `BetaManagedAgentsAutoPolicy object`

            The server decides each tool call individually: it judges, from the tool, its input, and the session content so far, whether the call is safe to execute or high-risk, and evaluates it to allow when judged safe and to deny when judged high-risk. A call the server cannot reach a judgement on evaluates to ask, or for some causes to deny, for example when the organization is out of credits or has reached a spend limit.

    - `BetaManagedAgentsMCPToolset object`

      - `type: "mcp_toolset"`

      - `configs: array of BetaManagedAgentsMCPToolConfig`

        - `enabled: boolean`

        - `name: string`

        - `permission_policy: BetaManagedAgentsAlwaysAllowPolicy or BetaManagedAgentsAlwaysAskPolicy or BetaManagedAgentsAutoPolicy`

          Permission policy for tool execution.

          - `BetaManagedAgentsAlwaysAllowPolicy object`

            Tool calls are automatically approved without user confirmation.

          - `BetaManagedAgentsAlwaysAskPolicy object`

            Tool calls require user confirmation before execution.

          - `BetaManagedAgentsAutoPolicy object`

            The server decides each tool call individually: it judges, from the tool, its input, and the session content so far, whether the call is safe to execute or high-risk, and evaluates it to allow when judged safe and to deny when judged high-risk. A call the server cannot reach a judgement on evaluates to ask, or for some causes to deny, for example when the organization is out of credits or has reached a spend limit.

      - `default_config: BetaManagedAgentsMCPToolsetDefaultConfig`

        Resolved default configuration for all tools from an MCP server.

        - `enabled: boolean`

        - `permission_policy: BetaManagedAgentsAlwaysAllowPolicy or BetaManagedAgentsAlwaysAskPolicy or BetaManagedAgentsAutoPolicy`

          Permission policy for tool execution.

          - `BetaManagedAgentsAlwaysAllowPolicy object`

            Tool calls are automatically approved without user confirmation.

          - `BetaManagedAgentsAlwaysAskPolicy object`

            Tool calls require user confirmation before execution.

          - `BetaManagedAgentsAutoPolicy object`

            The server decides each tool call individually: it judges, from the tool, its input, and the session content so far, whether the call is safe to execute or high-risk, and evaluates it to allow when judged safe and to deny when judged high-risk. A call the server cannot reach a judgement on evaluates to ask, or for some causes to deny, for example when the organization is out of credits or has reached a spend limit.

      - `mcp_server_name: string`

    - `BetaManagedAgentsCustomTool object`

      A custom tool as returned in API responses.

      - `type: "custom"`

      - `description: string`

      - `input_schema: BetaManagedAgentsCustomToolInputSchema`

        JSON Schema for custom tool input parameters.

        - `type: "object"`

        - `properties: optional map[unknown] or null`

        - `required: optional array of string or null`

      - `name: string`

      - `permission_policy: optional BetaManagedAgentsAlwaysAllowPolicy or BetaManagedAgentsAlwaysAskPolicy or BetaManagedAgentsAutoPolicy`

        Permission policy for this tool. Can be absent when none was set, which means always_allow.

        - `BetaManagedAgentsAlwaysAllowPolicy object`

          Tool calls are automatically approved without user confirmation.

        - `BetaManagedAgentsAlwaysAskPolicy object`

          Tool calls require user confirmation before execution.

        - `BetaManagedAgentsAutoPolicy object`

          The server decides each tool call individually: it judges, from the tool, its input, and the session content so far, whether the call is safe to execute or high-risk, and evaluates it to allow when judged safe and to deny when judged high-risk. A call the server cannot reach a judgement on evaluates to ask, or for some causes to deny, for example when the organization is out of credits or has reached a spend limit.

    - `BetaManagedAgentsMemoryToolset20261030 object`

      The memory toolset of an agent, with every default filled in.

      - `type: "memory_toolset_20261030"`

      - `configs: array of BetaManagedAgentsMemoryToolConfig`

        The entries the request sent, in its order. Empty if it sent none.

        - `type: BetaManagedAgentsMemoryToolName`

          The same value as `name`.

          - `"memory_list"`

          - `"memory_read"`

          - `"memory_search"`

          - `"memory_write"`

          - `"memory_str_replace"`

          - `"memory_append"`

          - `"memory_delete"`

        - `enabled: boolean`

        - `name: BetaManagedAgentsMemoryToolName`

          Memory tool identifier. `memory_list`, `memory_read` and `memory_search` read. `memory_write`, `memory_str_replace`, `memory_append` and `memory_delete` write.

        - `permission_policy: BetaManagedAgentsAlwaysAllowPolicy or BetaManagedAgentsAlwaysAskPolicy or BetaManagedAgentsAutoPolicy`

          Permission policy for tool execution.

          - `BetaManagedAgentsAlwaysAllowPolicy object`

            Tool calls are automatically approved without user confirmation.

          - `BetaManagedAgentsAlwaysAskPolicy object`

            Tool calls require user confirmation before execution.

          - `BetaManagedAgentsAutoPolicy object`

            The server decides each tool call individually: it judges, from the tool, its input, and the session content so far, whether the call is safe to execute or high-risk, and evaluates it to allow when judged safe and to deny when judged high-risk. A call the server cannot reach a judgement on evaluates to ask, or for some causes to deny, for example when the organization is out of credits or has reached a spend limit.

      - `default_config: BetaManagedAgentsAgentToolsetDefaultConfig`

        Resolved default configuration for agent tools.

  - `updated_at: string`

    When this version was written.

    format: date-time

  - `version: number`

    The agent's current version. Starts at 1 and increments when an update changes the agent.

    format: int32

  - `execution_identity: optional BetaManagedAgentsBedrockExecutionIdentity or null`

    The IAM role that a session of this agent can take when its create-session request names no role (see the text of `execution_identity` on create session), as an object: `{"type": "aws_role", "role_arn": "<role ARN>"}`. This field does not limit the roles of the agent's sessions: a create-session request can name another role. It is not the execution role of the session's sandbox. This field is null only for an agent that was stored with no role, which no request can create.

    - `BetaManagedAgentsAWSRoleExecutionIdentity object`

      An AWS IAM role principal as returned in API responses.

      - `type: "aws_role"`

      - `role_arn: string`

        The IAM role's ARN.

### Example

```bash
curl https://bedrock.$AWS_REGION.amazonaws.com/anthropic/v1/agents/$AGENT_ID \
    -H 'anthropic-version: 2026-10-21' \
    -H 'anthropic-beta: managed-agents-2026-04-01' \
    --aws-sigv4 "aws:amz:$AWS_REGION:bedrock" \
    --user "$AWS_ACCESS_KEY_ID:$AWS_SECRET_ACCESS_KEY" \
    -H "x-amz-security-token: $AWS_SESSION_TOKEN"
```

#### Response (200)

```json
{
  "id": "agent_011CZkYpogX7uDKUyvBTophP",
  "archived_at": null,
  "created_at": "2026-03-15T10:00:00Z",
  "created_by": {
    "arn": "arn:aws:iam::111122223333:role/ExampleRole",
    "role_id": "AROAEXAMPLEID",
    "type": "role_actor"
  },
  "description": "A general-purpose starter agent.",
  "mcp_servers": [
    {
      "gateway_arn": "arn:aws:bedrock-agentcore:us-east-1:111122223333:gateway/example-gateway-a1b2c3d4e5",
      "name": "example-mcp",
      "type": "aws_agentcore_gateway"
    }
  ],
  "metadata": {
    "foo": "bar"
  },
  "model": {
    "id": "us.anthropic.claude-sonnet-5-5",
    "effort": {
      "type": "low"
    },
    "inference_geo": "inference_geo",
    "speed": "standard"
  },
  "multiagent": null,
  "name": "My First Agent",
  "resource_arn": null,
  "skills": [
    {
      "path": "/workspace/skills",
      "type": "sandbox_path"
    }
  ],
  "system": "You are a general-purpose agent that can research, write code, run commands, and use connected tools to complete the user's task end to end.",
  "tools": [
    {
      "configs": [],
      "default_config": {
        "enabled": true,
        "permission_policy": {
          "type": "always_ask"
        }
      },
      "type": "agent_toolset_20260401"
    },
    {
      "configs": [],
      "default_config": {
        "enabled": true,
        "permission_policy": {
          "type": "always_ask"
        }
      },
      "mcp_server_name": "example-mcp",
      "type": "mcp_toolset"
    }
  ],
  "type": "agent",
  "updated_at": "2026-03-15T10:00:00Z",
  "version": 1,
  "execution_identity": {
    "role_arn": "arn:aws:iam::111122223333:role/ExampleAgentRole",
    "type": "aws_role"
  }
}
```

## Update Agent

**POST** `/anthropic/v1/agents/{agent_id}`

Update Agent

### Path parameters

- `agent_id: string`

  Unique identifier of the agent to update.

### Headers

- `"anthropic-version": optional string`

  The version of the Claude API you want to use.

  Read more about versioning and our version history [here](https://platform.claude.com/docs/en/api/versioning?sdk=http).

- `"anthropic-beta": optional array of AnthropicBeta`

  This endpoint is in beta: requests must send `managed-agents-2026-04-01` in this header.

  - `string`

  - `"computer-use-2024-10-22"`

  - `"computer-use-2025-01-24"`

  - `"output-128k-2025-02-19"`

  - `"mcp-client-2025-04-04"`

  - `"mcp-client-2025-11-20"`

  - `"dev-full-thinking-2025-05-14"`

  - `"interleaved-thinking-2025-05-14"`

  - `"code-execution-2025-05-22"`

  - `"context-1m-2025-08-07"`

  - `"context-management-2025-06-27"`

  - `"model-context-window-exceeded-2025-08-26"`

  - `"fast-mode-2026-02-01"`

  - `"output-300k-2026-03-24"`

  - `"user-profiles-2026-03-24"`

  - `"user-profiles-2026-08-18"`

  - `"user-profiles-2026-09-04"`

  - `"advisor-tool-2026-03-01"`

  - `"managed-agents-2026-04-01"`

  - `"dreaming-2026-04-21"`

  - `"thinking-token-count-2026-05-13"`

  - `"server-side-fallback-2026-06-01"`

  - `"server-side-fallback-2026-07-01"`

  - `"fallback-credit-2026-06-01"`

  - `"fallback-credit-2026-07-01"`

  - `"agent-memory-2026-07-22"`

  - `"mid-conversation-tool-changes-2026-07-01"`

  - `"compact-2026-01-12"`

  - `"computer-use-2025-11-24"`

  - `"mcp-tunnels-2026-06-22"`

  - `"structured-outputs-2025-11-13"`

  - `"task-budgets-2026-03-13"`

  - `"thinking-display-updates-2026-08-18"`

  - `"mid-conversation-output-config-2026-07-01"`

  - `"thinking-binding-controls-2026-08-01"`

  - `"mid-conversation-system-clear-at-2026-08-21"`

  - `"compact-2026-09-04"`

  - `"inline-tools-2026-09-15"`

  - `"mcp-client-2026-09-15"`

  - `"ce-plugins-2026-09-01"`

  - `"spend-limit-reads-2026-09-26"`

  - `"telemetry-destinations-2026-08-11"`

  - `"webhooks-2026-10-07"`

  - `"admin-user-sign-out-2026-10-08"`

  - `"message-threads-2026-08-12"`

  - `"analytics-usage-cost-2026-08-24"`

  - `"experimental-claude-tag-2026-10-21"`

  - `"admin-ip-allowlist-2026-10-22"`

  - `"ce-claude-code-managed-settings-2026-10-06"`

  - `"ce-connectors-2026-09-16"`

  - `"ce-project-tags-2026-10-09"`

  - `"efs-2026-10-01"`

  - `"google-managed-data-controls-2026-09-01"`

  - `"mcp-client-2026-11-21"`

  - `"platform-efs-attestation-2026-11-05"`

  - `"resumption-2026-10-08"`

  - `"thinking-display-titles-2026-12-01"`

  - `"user-profiles-billing-2026-10-01"`

### Body parameters

- `description: optional string or null`

  Description. Omit to preserve; send null to clear.

  maxLength: 2048

- `mcp_servers: optional array of BetaManagedAgentsGatewayMCPServerParams or null`

  MCP servers. Full replacement. Omit to preserve; send empty array or `null` to clear. Names must be unique. Maximum 20. Every server must be referenced by an `mcp_toolset` in the agent's resulting `tools`; unreferenced servers are rejected.

  - `BetaManagedAgentsAWSAgentCoreGatewayMCPServerParams object`

    MCP server connection through an Amazon Bedrock AgentCore gateway.

    - `type: "aws_agentcore_gateway"`

    - `gateway_arn: string`

      ARN of the gateway. Each server of an agent names a different gateway.

      minLength: 1, maxLength: 2048, pattern: ^arn:aws:bedrock-agentcore:[a-z]{2}(-[a-z]+)+-[0-9]:[0-9]{12}:gateway/([0-9a-z]-?){1,48}-[0-9a-z]{10}$

    - `name: string`

      Unique name for this server, referenced by mcp_toolset configurations. 1-255 characters.

      minLength: 1, maxLength: 255

- `metadata: optional map[string] or null`

  Changes to the metadata. Set a key to a string to add or replace it, or to null to delete it. Omit this field to keep the metadata as it is. Do not set the whole field to null. It does not clear the metadata: the service either ignores the null or fails the request with a 400 error and saves nothing. To clear the metadata, set each key to null. The stored metadata is limited to 16 keys (up to 64 characters each) with values up to 512 characters.

- `model: optional string or BetaManagedAgentsBedrockModelConfigParams`

  Model identifier. Amazon Bedrock takes an inference profile ID, such as `us.anthropic.claude-sonnet-5-5`. The prefix of the ID, such as `us.`, `eu.` or `global.`, decides where the model runs. Amazon Bedrock refuses these with a 400 error: a Claude model name (`claude-sonnet-5-5`), an ID with no geography prefix (`anthropic.claude-sonnet-5-5`) and an inference profile ARN. Send the inference profile ID as a string, or as `id` in an object. Full replacement. Omit to preserve. Cannot be cleared.

  - `string`

  - `BetaManagedAgentsBedrockModelConfigParams object`

    An object that defines additional configuration control over model use

    - `id: string`

      The inference profile ID of the model, such as `us.anthropic.claude-sonnet-5-5`.

      minLength: 1, maxLength: 256

    - `effort: optional "low" or "medium" or "high" or 2 more or BetaManagedAgentsEffortLow or BetaManagedAgentsEffortMedium or 3 more or null`

      How hard Claude works on each inference call. Accepts a bare level string (`"high"`) or `{"type": "high"}`. When omitted, the model's default level applies, if the model has one. An agent update that omits it and sends the stored model ID keeps the stored level, if the model still accepts that level.

      - `"low"`

        Low effort. Favors latency over reasoning depth.

      - `"medium"`

        Medium effort. Balances latency and reasoning depth.

      - `"high"`

        High effort. Favors reasoning depth.

      - `"xhigh"`

        Extra-high effort. Not all models accept this level.

      - `"max"`

        Maximum effort. Favors reasoning depth over latency.

      - `BetaManagedAgentsEffortLow object`

        Low effort. Favors latency over reasoning depth.

        - `type: "low"`

      - `BetaManagedAgentsEffortMedium object`

        Medium effort. Balances latency and reasoning depth.

        - `type: "medium"`

      - `BetaManagedAgentsEffortHigh object`

        High effort. Favors reasoning depth.

        - `type: "high"`

      - `BetaManagedAgentsEffortXHigh object`

        Extra-high effort. Not all models accept this level.

        - `type: "xhigh"`

      - `BetaManagedAgentsEffortMax object`

        Maximum effort. Favors reasoning depth over latency.

        - `type: "max"`

- `multiagent: optional BetaManagedAgentsBedrockMultiagentParams or null`

  Multiagent orchestration configuration. Amazon Bedrock supports only the `coordinator` type: a request with any other type fails with a 400 error. Full replacement. Omit to preserve; send null to clear.

  - `BetaManagedAgentsBedrockMultiagentCoordinatorParams object`

    A coordinator topology: the session's primary thread orchestrates work by spawning session threads, each running an agent drawn from the `agents` roster.

    - `type: "coordinator"`

    - `agents: array of BetaManagedAgentsBedrockMultiagentRosterEntryParams`

      Agents the coordinator may spawn as session threads. 1–20 entries. Each entry is an agent ID string, a versioned `{"type":"agent","id","version"}` reference, or `{"type":"self"}` to allow recursive self-invocation. Entries must reference distinct agents (after resolving `self` and string forms); at most one `self`. No two entries can name agents with the same name, in any letter case. Referenced agents must exist, must not be archived, and must not themselves have `multiagent` set (depth limit 1).

      - `string`

      - `BetaManagedAgentsAgentParams object`

        Specification for an Agent. Provide a specific `version` or use the short-form `agent="agent_id"` for the most recent version

        - `type: "agent"`

        - `id: string`

          The `agent` ID.

          minLength: 1, maxLength: 128

        - `version: optional number`

          The specific `agent` version to use. Omit to use the latest version. Must be at least 1 if specified.

          format: int32

      - `BetaManagedAgentsMultiagentSelfParams object`

        Sentinel roster entry meaning "the agent that owns this configuration". Resolved server-side to a concrete agent reference.

        - `type: "self"`

- `name: optional string`

  Human-readable name. Must be non-empty. Omit to preserve. Cannot be cleared.

  minLength: 1, maxLength: 256

- `skills: optional array of BetaManagedAgentsSandboxSkillParams or null`

  Folders of skills. Full replacement. Omit to preserve; send empty array or null to clear. Maximum 20.

  - `BetaManagedAgentsSandboxPathSkillParams object`

    A folder in the session's sandbox that contains skills. The session's agent must have the `read` tool enabled.

    - `type: "sandbox_path"`

    - `path: string`

      Absolute path of the folder. Up to 1024 printable ASCII characters, with no ".." segment and no template variable. Not `/mnt/memory` or anything under it, because sessions write there.

      minLength: 1, maxLength: 1024, pattern: ^/[\x20-\x7E]*$

  - `BetaManagedAgentsS3MountSkillParams object`

    An S3 folder that contains skills. It is mounted read-only at `mount_path` each time the session's sandbox starts. If S3 folders and files are not turned on for your account, any request that names this entry fails with a 400 error: ask your AWS contact. The session's `environment_id` must name an AgentCore Runtime on platform version V2, or an endpoint of one, and that runtime's image must be able to mount S3 folders (the Claude Managed Agents for Amazon Bedrock guide shows how to build one). Otherwise the create-session request fails with a 400 error, or every start of the sandbox fails with `s3_mount_error`. The session's agent must have the `read` tool enabled. The sandbox's execution role must be able to list and read the folder. That role is not the one in `execution_identity`.

    - `type: "s3_mount"`

    - `mount_path: string`

      Where the folder is mounted in the sandbox: a path under `/mnt/` of letters, digits, `.`, `_`, `-` and `/`, with no empty, "." or ".." segment and no trailing `/`. Up to 1024 characters, and up to 255 characters in each segment. A segment is the text between two `/`, or the text after the last `/`. Not `/mnt/workspace`, `/mnt/memory`, or anything under either.

      maxLength: 1024, pattern: ^/mnt(/[A-Za-z0-9._-]+)+$

    - `region: string`

      AWS Region of the bucket, such as `us-east-1`.

      minLength: 1, maxLength: 32, pattern: ^[a-z]{2}(-[a-z]+)+-[0-9]+$

    - `s3_uri: string`

      The S3 folder, as `s3://bucket/folder/` with one or more folder names. Up to 1024 characters, with any `{session_id}` filled in. The bucket must be a general purpose bucket. Use the bucket's name, not an access point alias. A folder name can be the template variable `{session_id}`. Send those characters as written: the service replaces them with each session's own ID when that session is created.

      maxLength: 1024, pattern: ^s3://[a-z0-9][a-z0-9.-]{1,61}[a-z0-9](/(\{session_id\}|[A-Za-z0-9][A-Za-z0-9._-]{0,254}))+/?$

- `system: optional string or null`

  System prompt. Omit to preserve; send null to clear.

  maxLength: 100000

- `tools: optional array of BetaManagedAgentsBedrockAgentToolParams or null`

  Tool configurations available to the agent. Full replacement. Omit to preserve; send empty array or null to clear. Maximum 256. `web_fetch` and `web_search` are not supported on Amazon Bedrock: a `configs` entry that names either fails with a 400 error.

  - `BetaManagedAgentsAgentToolset20260401Params object`

    Configuration for built-in agent tools. Use this to enable or disable groups of tools available to the agent.

    - `type: "agent_toolset_20260401"`

    - `configs: optional array of BetaManagedAgentsAgentToolConfigParams`

      Per-tool configuration overrides.

      - `BetaManagedAgentsBashToolConfigParams object`

        Configuration override for the bash tool.

        - `type: optional "bash"`

        - `name: "bash"`

          Must be "bash".

        - `enabled: optional boolean or null`

          Whether this tool is enabled and available to Claude. Overrides the default_config setting.

        - `permission_policy: optional BetaManagedAgentsAlwaysAllowPolicy or BetaManagedAgentsAlwaysAskPolicy or BetaManagedAgentsAutoPolicy or null`

          Permission policy for this tool. Controls whether tool calls are auto-approved or require confirmation.

          - `BetaManagedAgentsAlwaysAllowPolicy object`

            Tool calls are automatically approved without user confirmation.

            - `type: "always_allow"`

          - `BetaManagedAgentsAlwaysAskPolicy object`

            Tool calls require user confirmation before execution.

            - `type: "always_ask"`

          - `BetaManagedAgentsAutoPolicy object`

            The server decides each tool call individually: it judges, from the tool, its input, and the session content so far, whether the call is safe to execute or high-risk, and evaluates it to allow when judged safe and to deny when judged high-risk. A call the server cannot reach a judgement on evaluates to ask, or for some causes to deny, for example when the organization is out of credits or has reached a spend limit.

            - `type: "auto"`

      - `BetaManagedAgentsEditToolConfigParams object`

        Configuration override for the edit tool.

        - `type: optional "edit"`

        - `name: "edit"`

          Must be "edit".

        - `enabled: optional boolean or null`

          Whether this tool is enabled and available to Claude. Overrides the default_config setting.

        - `permission_policy: optional BetaManagedAgentsAlwaysAllowPolicy or BetaManagedAgentsAlwaysAskPolicy or BetaManagedAgentsAutoPolicy or null`

          Permission policy for this tool. Controls whether tool calls are auto-approved or require confirmation.

          - `BetaManagedAgentsAlwaysAllowPolicy object`

            Tool calls are automatically approved without user confirmation.

          - `BetaManagedAgentsAlwaysAskPolicy object`

            Tool calls require user confirmation before execution.

          - `BetaManagedAgentsAutoPolicy object`

            The server decides each tool call individually: it judges, from the tool, its input, and the session content so far, whether the call is safe to execute or high-risk, and evaluates it to allow when judged safe and to deny when judged high-risk. A call the server cannot reach a judgement on evaluates to ask, or for some causes to deny, for example when the organization is out of credits or has reached a spend limit.

      - `BetaManagedAgentsReadToolConfigParams object`

        Configuration override for the read tool.

        - `type: optional "read"`

        - `name: "read"`

          Must be "read".

        - `enabled: optional boolean or null`

          Whether this tool is enabled and available to Claude. Overrides the default_config setting.

        - `permission_policy: optional BetaManagedAgentsAlwaysAllowPolicy or BetaManagedAgentsAlwaysAskPolicy or BetaManagedAgentsAutoPolicy or null`

          Permission policy for this tool. Controls whether tool calls are auto-approved or require confirmation.

          - `BetaManagedAgentsAlwaysAllowPolicy object`

            Tool calls are automatically approved without user confirmation.

          - `BetaManagedAgentsAlwaysAskPolicy object`

            Tool calls require user confirmation before execution.

          - `BetaManagedAgentsAutoPolicy object`

            The server decides each tool call individually: it judges, from the tool, its input, and the session content so far, whether the call is safe to execute or high-risk, and evaluates it to allow when judged safe and to deny when judged high-risk. A call the server cannot reach a judgement on evaluates to ask, or for some causes to deny, for example when the organization is out of credits or has reached a spend limit.

      - `BetaManagedAgentsWriteToolConfigParams object`

        Configuration override for the write tool.

        - `type: optional "write"`

        - `name: "write"`

          Must be "write".

        - `enabled: optional boolean or null`

          Whether this tool is enabled and available to Claude. Overrides the default_config setting.

        - `permission_policy: optional BetaManagedAgentsAlwaysAllowPolicy or BetaManagedAgentsAlwaysAskPolicy or BetaManagedAgentsAutoPolicy or null`

          Permission policy for this tool. Controls whether tool calls are auto-approved or require confirmation.

          - `BetaManagedAgentsAlwaysAllowPolicy object`

            Tool calls are automatically approved without user confirmation.

          - `BetaManagedAgentsAlwaysAskPolicy object`

            Tool calls require user confirmation before execution.

          - `BetaManagedAgentsAutoPolicy object`

            The server decides each tool call individually: it judges, from the tool, its input, and the session content so far, whether the call is safe to execute or high-risk, and evaluates it to allow when judged safe and to deny when judged high-risk. A call the server cannot reach a judgement on evaluates to ask, or for some causes to deny, for example when the organization is out of credits or has reached a spend limit.

      - `BetaManagedAgentsGlobToolConfigParams object`

        Configuration override for the glob tool.

        - `type: optional "glob"`

        - `name: "glob"`

          Must be "glob".

        - `enabled: optional boolean or null`

          Whether this tool is enabled and available to Claude. Overrides the default_config setting.

        - `permission_policy: optional BetaManagedAgentsAlwaysAllowPolicy or BetaManagedAgentsAlwaysAskPolicy or BetaManagedAgentsAutoPolicy or null`

          Permission policy for this tool. Controls whether tool calls are auto-approved or require confirmation.

          - `BetaManagedAgentsAlwaysAllowPolicy object`

            Tool calls are automatically approved without user confirmation.

          - `BetaManagedAgentsAlwaysAskPolicy object`

            Tool calls require user confirmation before execution.

          - `BetaManagedAgentsAutoPolicy object`

            The server decides each tool call individually: it judges, from the tool, its input, and the session content so far, whether the call is safe to execute or high-risk, and evaluates it to allow when judged safe and to deny when judged high-risk. A call the server cannot reach a judgement on evaluates to ask, or for some causes to deny, for example when the organization is out of credits or has reached a spend limit.

      - `BetaManagedAgentsGrepToolConfigParams object`

        Configuration override for the grep tool.

        - `type: optional "grep"`

        - `name: "grep"`

          Must be "grep".

        - `enabled: optional boolean or null`

          Whether this tool is enabled and available to Claude. Overrides the default_config setting.

        - `permission_policy: optional BetaManagedAgentsAlwaysAllowPolicy or BetaManagedAgentsAlwaysAskPolicy or BetaManagedAgentsAutoPolicy or null`

          Permission policy for this tool. Controls whether tool calls are auto-approved or require confirmation.

          - `BetaManagedAgentsAlwaysAllowPolicy object`

            Tool calls are automatically approved without user confirmation.

          - `BetaManagedAgentsAlwaysAskPolicy object`

            Tool calls require user confirmation before execution.

          - `BetaManagedAgentsAutoPolicy object`

            The server decides each tool call individually: it judges, from the tool, its input, and the session content so far, whether the call is safe to execute or high-risk, and evaluates it to allow when judged safe and to deny when judged high-risk. A call the server cannot reach a judgement on evaluates to ask, or for some causes to deny, for example when the organization is out of credits or has reached a spend limit.

      - `BetaManagedAgentsWebFetchToolConfigParams object`

        Configuration override for the web_fetch tool.

        - `type: optional "web_fetch"`

        - `name: "web_fetch"`

          Must be "web_fetch".

        - `allowed_domains: optional array of string`

          Only fetch URLs whose host is one of these domains or a subdomain of one. Each entry is a plain hostname like "docs.example.com" (no scheme, port, or path). At most 64 entries; an empty list is rejected (omit the field instead). Cannot be combined with blocked_domains.

        - `blocked_domains: optional array of string`

          Never fetch URLs whose host is one of these domains or a subdomain of one. Each entry is a plain hostname like "ads.example.com" (no scheme, port, or path). At most 64 entries; an empty list is rejected (omit the field instead). Cannot be combined with allowed_domains.

        - `enabled: optional boolean or null`

          Whether this tool is enabled and available to Claude. Overrides the default_config setting.

        - `max_content_tokens: optional number or null`

          Maximum number of tokens of fetched text content to include in context per call. Does not apply to binary content such as PDFs.

          format: int32

        - `permission_policy: optional BetaManagedAgentsAlwaysAllowPolicy or BetaManagedAgentsAlwaysAskPolicy or BetaManagedAgentsAutoPolicy or null`

          Permission policy for this tool. Controls whether tool calls are auto-approved or require confirmation.

          - `BetaManagedAgentsAlwaysAllowPolicy object`

            Tool calls are automatically approved without user confirmation.

          - `BetaManagedAgentsAlwaysAskPolicy object`

            Tool calls require user confirmation before execution.

          - `BetaManagedAgentsAutoPolicy object`

            The server decides each tool call individually: it judges, from the tool, its input, and the session content so far, whether the call is safe to execute or high-risk, and evaluates it to allow when judged safe and to deny when judged high-risk. A call the server cannot reach a judgement on evaluates to ask, or for some causes to deny, for example when the organization is out of credits or has reached a spend limit.

        - `url_sources: optional BetaManagedAgentsWebFetchURLSourcesParams or null`

          Which sources contribute URLs the tool may fetch. Omit to allow every source.

          - `client_tool_results: optional BetaManagedAgentsWebFetchURLSourceToolFilterParams or null`

            Which custom tools' results contribute URLs that may be fetched: "all" (the default), "none", or an only or except list. Each name in a list must be a custom tool in the same tools array.

            - `BetaManagedAgentsWebFetchURLSourceShorthand = "all" or "none"`

              String form of a url_sources value that has no field other than its type: "all" means {"type": "all"} and "none" means {"type": "none"}.

              - `"all"`

              - `"none"`

            - `BetaManagedAgentsWebFetchURLSourceToolFilter = BetaManagedAgentsWebFetchURLSourceAll or BetaManagedAgentsWebFetchURLSourceNone or BetaManagedAgentsWebFetchURLSourceOnly or BetaManagedAgentsWebFetchURLSourceExcept`

              Which tools' results contribute URLs that may be fetched.

              - `BetaManagedAgentsWebFetchURLSourceAll object`

                Every URL from this source may be fetched. This is the default.

                - `type: "all"`

              - `BetaManagedAgentsWebFetchURLSourceNone object`

                This source contributes no URLs that may be fetched.

                - `type: "none"`

              - `BetaManagedAgentsWebFetchURLSourceOnly object`

                Only the named tools' results contribute URLs that may be fetched.

                - `type: "only"`

                - `tools: array of BetaManagedAgentsWebFetchURLSourceToolReference`

                  The tools whose results contribute. Between 1 and 128 entries, each with a different name. An empty list is rejected; use "none" to allow no tool's results.

                  - `type: "tool_reference"`

                    Must be "tool_reference".

                  - `name: string`

                    Name of the tool. Compared exactly, so upper and lower case letters are different.

                    minLength: 1, maxLength: 128

              - `BetaManagedAgentsWebFetchURLSourceExcept object`

                Every tool's results contribute URLs that may be fetched, except the named tools' results.

                - `type: "except"`

                - `tools: array of BetaManagedAgentsWebFetchURLSourceToolReference`

                  The tools whose results do not contribute. Between 1 and 128 entries, each with a different name. An empty list is rejected; use "all" to leave out no tool's results.

                  - `type: "tool_reference"`

                    Must be "tool_reference".

                  - `name: string`

                    Name of the tool. Compared exactly, so upper and lower case letters are different.

                    minLength: 1, maxLength: 128

          - `server_tool_results: optional BetaManagedAgentsWebFetchURLSourceToolFilterParams or null`

            Which of the web_search and web_fetch tools' results contribute URLs that may be fetched: "all" (the default), "none", or an only or except list. Each name in a list must be "web_search" or "web_fetch".

          - `user_input: optional BetaManagedAgentsWebFetchURLSourceUserInputParams or null`

            Whether URLs in the text of user messages may be fetched: "all" (the default) or "none".

            - `BetaManagedAgentsWebFetchURLSourceShorthand = "all" or "none"`

              String form of a url_sources value that has no field other than its type: "all" means {"type": "all"} and "none" means {"type": "none"}.

            - `BetaManagedAgentsWebFetchURLSourceUserInput = BetaManagedAgentsWebFetchURLSourceAll or BetaManagedAgentsWebFetchURLSourceNone`

              Whether URLs in the text of user messages may be fetched.

              - `BetaManagedAgentsWebFetchURLSourceAll object`

                Every URL from this source may be fetched. This is the default.

              - `BetaManagedAgentsWebFetchURLSourceNone object`

                This source contributes no URLs that may be fetched.

      - `BetaManagedAgentsWebSearchToolConfigParams object`

        Configuration override for the web_search tool.

        - `type: optional "web_search"`

        - `name: "web_search"`

          Must be "web_search".

        - `allowed_domains: optional array of string`

          Only return search results whose host is one of these domains or a subdomain of one. Each entry is a plain hostname like "docs.example.com" (no scheme or port; an optional path suffix is accepted). At most 64 entries; an empty list is rejected (omit the field instead). Cannot be combined with blocked_domains.

        - `blocked_domains: optional array of string`

          Never return search results whose host is one of these domains or a subdomain of one. Each entry is a plain hostname like "ads.example.com" (no scheme or port; an optional path suffix is accepted). At most 64 entries; an empty list is rejected (omit the field instead). Cannot be combined with allowed_domains.

        - `enabled: optional boolean or null`

          Whether this tool is enabled and available to Claude. Overrides the default_config setting.

        - `permission_policy: optional BetaManagedAgentsAlwaysAllowPolicy or BetaManagedAgentsAlwaysAskPolicy or BetaManagedAgentsAutoPolicy or null`

          Permission policy for this tool. Controls whether tool calls are auto-approved or require confirmation.

          - `BetaManagedAgentsAlwaysAllowPolicy object`

            Tool calls are automatically approved without user confirmation.

          - `BetaManagedAgentsAlwaysAskPolicy object`

            Tool calls require user confirmation before execution.

          - `BetaManagedAgentsAutoPolicy object`

            The server decides each tool call individually: it judges, from the tool, its input, and the session content so far, whether the call is safe to execute or high-risk, and evaluates it to allow when judged safe and to deny when judged high-risk. A call the server cannot reach a judgement on evaluates to ask, or for some causes to deny, for example when the organization is out of credits or has reached a spend limit.

        - `user_location: optional BetaManagedAgentsUserLocation or null`

          Approximate user location for search result localization.

          - `type: "approximate"`

            Location precision. Only "approximate" is supported.

          - `city: optional string or null`

            City name.

            minLength: 1, maxLength: 255

          - `country: optional string or null`

            Two-letter ISO 3166-1 country code, uppercase.

            pattern: ^[A-Z]{2}$

          - `region: optional string or null`

            Region or state name.

            minLength: 1, maxLength: 255

          - `timezone: optional string or null`

            IANA timezone identifier, e.g. "America/Los_Angeles".

            minLength: 1, maxLength: 255

    - `default_config: optional BetaManagedAgentsAgentToolsetDefaultConfigParams or null`

      Default configuration applied to all tools in this set.

      - `enabled: optional boolean or null`

        Whether tools are enabled and available to Claude by default. Defaults to true if not specified.

      - `permission_policy: optional BetaManagedAgentsAlwaysAllowPolicy or BetaManagedAgentsAlwaysAskPolicy or BetaManagedAgentsAutoPolicy or null`

        Default permission policy for tools. Controls whether tool calls are auto-approved or require confirmation.

        - `BetaManagedAgentsAlwaysAllowPolicy object`

          Tool calls are automatically approved without user confirmation.

        - `BetaManagedAgentsAlwaysAskPolicy object`

          Tool calls require user confirmation before execution.

        - `BetaManagedAgentsAutoPolicy object`

          The server decides each tool call individually: it judges, from the tool, its input, and the session content so far, whether the call is safe to execute or high-risk, and evaluates it to allow when judged safe and to deny when judged high-risk. A call the server cannot reach a judgement on evaluates to ask, or for some causes to deny, for example when the organization is out of credits or has reached a spend limit.

  - `BetaManagedAgentsMCPToolsetParams object`

    Configuration for tools from an MCP server defined in `mcp_servers`.

    - `type: "mcp_toolset"`

    - `mcp_server_name: string`

      Name of the MCP server. Must match a server name from the mcp_servers array. 1-255 characters.

      minLength: 1, maxLength: 255

    - `configs: optional array of BetaManagedAgentsMCPToolConfigParams`

      Per-tool configuration overrides.

      - `name: string`

        Name of the MCP tool to configure. 1-128 characters.

        minLength: 1, maxLength: 128

      - `enabled: optional boolean or null`

        Whether this tool is enabled. Overrides the `default_config` setting.

      - `permission_policy: optional BetaManagedAgentsAlwaysAllowPolicy or BetaManagedAgentsAlwaysAskPolicy or BetaManagedAgentsAutoPolicy or null`

        Permission policy for this tool. Overrides the `default_config` setting.

        - `BetaManagedAgentsAlwaysAllowPolicy object`

          Tool calls are automatically approved without user confirmation.

        - `BetaManagedAgentsAlwaysAskPolicy object`

          Tool calls require user confirmation before execution.

        - `BetaManagedAgentsAutoPolicy object`

          The server decides each tool call individually: it judges, from the tool, its input, and the session content so far, whether the call is safe to execute or high-risk, and evaluates it to allow when judged safe and to deny when judged high-risk. A call the server cannot reach a judgement on evaluates to ask, or for some causes to deny, for example when the organization is out of credits or has reached a spend limit.

    - `default_config: optional BetaManagedAgentsMCPToolsetDefaultConfigParams or null`

      Default configuration for all tools from this server.

      - `enabled: optional boolean or null`

        Whether tools are enabled by default. Defaults to true if not specified.

      - `permission_policy: optional BetaManagedAgentsAlwaysAllowPolicy or BetaManagedAgentsAlwaysAskPolicy or BetaManagedAgentsAutoPolicy or null`

        Default permission policy for tools from this server.

        - `BetaManagedAgentsAlwaysAllowPolicy object`

          Tool calls are automatically approved without user confirmation.

        - `BetaManagedAgentsAlwaysAskPolicy object`

          Tool calls require user confirmation before execution.

        - `BetaManagedAgentsAutoPolicy object`

          The server decides each tool call individually: it judges, from the tool, its input, and the session content so far, whether the call is safe to execute or high-risk, and evaluates it to allow when judged safe and to deny when judged high-risk. A call the server cannot reach a judgement on evaluates to ask, or for some causes to deny, for example when the organization is out of credits or has reached a spend limit.

  - `BetaManagedAgentsCustomToolParams object`

    A custom tool that the API client runs rather than the agent. Calls reach the client as `agent.custom_tool_use` events, and each event says what the client does next. The tool's `permission_policy` sets how the server decides each call: it allows the call (`always_allow`), asks for a `user.tool_confirmation` first (`always_ask`), or judges each call and can allow it, ask or refuse it (`auto`).

    - `type: "custom"`

    - `description: string`

      Description of what the tool does, shown to the agent to help it decide when to use the tool.

      minLength: 1

    - `input_schema: BetaManagedAgentsCustomToolInputSchema`

      JSON Schema defining the expected input parameters for the tool.

      - `type: "object"`

      - `properties: optional map[unknown] or null`

      - `required: optional array of string or null`

    - `name: string`

      Unique name for the tool. 1-128 characters; letters, digits, underscores, and hyphens.

      minLength: 1, maxLength: 128, pattern: ^[a-zA-Z0-9_-]{1,128}$

    - `permission_policy: optional BetaManagedAgentsAlwaysAllowPolicy or BetaManagedAgentsAlwaysAskPolicy or BetaManagedAgentsAutoPolicy or null`

      Permission policy for this tool, evaluated by the server for each call. The decision is in `evaluated_permission` on the call's `agent.custom_tool_use` event. On allow the client runs the tool and sends `user.custom_tool_result`. On ask the client first answers with `user.tool_confirmation` naming the event id and, if it allowed the call, runs the tool and sends `user.custom_tool_result` for the same id. On deny the client does not run the tool: the server closes the call with an error result itself, any result the client sends for that id has no effect, and the agent continues. Defaults to always_allow.

      - `BetaManagedAgentsAlwaysAllowPolicy object`

        Tool calls are automatically approved without user confirmation.

      - `BetaManagedAgentsAlwaysAskPolicy object`

        Tool calls require user confirmation before execution.

      - `BetaManagedAgentsAutoPolicy object`

        The server decides each tool call individually: it judges, from the tool, its input, and the session content so far, whether the call is safe to execute or high-risk, and evaluates it to allow when judged safe and to deny when judged high-risk. A call the server cannot reach a judgement on evaluates to ask, or for some causes to deny, for example when the organization is out of credits or has reached a spend limit.

  - `BetaManagedAgentsMemoryToolset20261030Params object`

    Gives an agent the memory tools, through which it reads and writes the memory stores attached to its session. An entry with `type` alone enables every memory tool with `always_allow`.

    A thread is offered a memory tool only if its own agent's entry enables it and the session has a `memory_store` resource. A writing tool also needs a store attached `read_write`.

    - `type: "memory_toolset_20261030"`

    - `configs: optional array of BetaManagedAgentsMemoryToolConfigParams or null`

      Per-tool configuration overrides. Null is treated as an empty array.

      - `type: optional BetaManagedAgentsMemoryToolName`

        Optional. Must equal `name`.

        - `"memory_list"`

        - `"memory_read"`

        - `"memory_search"`

        - `"memory_write"`

        - `"memory_str_replace"`

        - `"memory_append"`

        - `"memory_delete"`

      - `name: BetaManagedAgentsMemoryToolName`

        The memory tool this entry configures. At most one entry per tool.

      - `enabled: optional boolean or null`

        Whether this tool is enabled and available to Claude. Overrides the default_config setting.

      - `permission_policy: optional BetaManagedAgentsAlwaysAllowPolicy or BetaManagedAgentsAlwaysAskPolicy or BetaManagedAgentsAutoPolicy or null`

        Permission policy for this tool. Overrides the default_config setting.

        - `BetaManagedAgentsAlwaysAllowPolicy object`

          Tool calls are automatically approved without user confirmation.

        - `BetaManagedAgentsAlwaysAskPolicy object`

          Tool calls require user confirmation before execution.

        - `BetaManagedAgentsAutoPolicy object`

          The server decides each tool call individually: it judges, from the tool, its input, and the session content so far, whether the call is safe to execute or high-risk, and evaluates it to allow when judged safe and to deny when judged high-risk. A call the server cannot reach a judgement on evaluates to ask, or for some causes to deny, for example when the organization is out of credits or has reached a spend limit.

    - `default_config: optional BetaManagedAgentsAgentToolsetDefaultConfigParams or null`

      Default configuration applied to all tools in this set. Defaults: `enabled` true, `permission_policy` `always_allow`.

- `version: optional number or null`

  The agent's current version, used to prevent concurrent overwrites. Obtain this value from a create or retrieve response. Must be at least 1 if specified. When supplied, the request fails if it does not match the server's current version; omit, or send null, to apply the update unconditionally.

  format: int32

### Returns

- `BetaManagedAgentsBedrockAgent object`

  A Managed Agents `agent` on Amazon Bedrock.

  - `type: "agent"`

  - `id: string`

    Unique identifier of the agent.

    pattern: ^agent_(local_)?01[1-9A-HJ-NP-Za-km-z]{22}$

  - `archived_at: string or null`

    When the agent was archived. Null if not archived.

    format: date-time

  - `created_at: string`

    When version 1 was created. The same on every version.

    format: date-time

  - `created_by: BetaManagedAgentsCallerIdentity or null`

    The caller that created the agent. The same on every version. Null when no creator was recorded.

    - `BetaManagedAgentsPersonActor object`

      A person who signed in through an identity provider.

      - `type: "person_actor"`

      - `issuer: string`

        The person's identity provider.

        maxLength: 512

      - `subject: string`

        The person's subject at that identity provider.

        maxLength: 1024

    - `BetaManagedAgentsRoleActor object`

      An IAM role.

      - `type: "role_actor"`

      - `arn: string`

        The IAM role's ARN.

        maxLength: 768

      - `role_id: string`

        The IAM role's unique ID.

        maxLength: 128

    - `BetaManagedAgentsIAMUserActor object`

      An IAM user.

      - `type: "iam_user_actor"`

      - `arn: string`

        The IAM user's ARN at the time of the request. Renaming the user changes its ARN and not its ID.

        maxLength: 768

      - `iam_user_id: string`

        The IAM user's unique ID.

        maxLength: 128

    - `BetaManagedAgentsRootUserActor object`

      The root user of an AWS account.

      - `type: "root_user_actor"`

      - `arn: string`

        The root user's ARN.

        maxLength: 768

  - `description: string or null`

    Description of what the agent does. Null until set.

  - `mcp_servers: array of BetaManagedAgentsGatewayMCPServer`

    MCP servers the agent connects to.

    - `BetaManagedAgentsAWSAgentCoreGatewayMCPServer object`

      MCP server connection through an Amazon Bedrock AgentCore gateway as returned in API responses.

      - `type: "aws_agentcore_gateway"`

      - `gateway_arn: string`

        ARN of the gateway.

      - `name: string`

        Unique name of this server, referenced by mcp_toolset configurations.

  - `metadata: map[string]`

    Arbitrary key-value metadata.

  - `model: BetaManagedAgentsModelConfig`

    Model the agent uses.

    - `id: BetaManagedAgentsModel`

      The model that will power your agent.

      See [models](https://docs.anthropic.com/en/docs/models-overview) for additional details and options.

      - `"claude-opus-5-6"`

        Powerful intelligence for coding, knowledge work, and long-running agents

      - `"claude-sonnet-5-6"`

        Efficient model for coding and agents

      - `"claude-fable-5-2"`

        Built for the most ambitious work in coding, enterprise workflows, and the sciences

      - `"claude-haiku-5-5"`

        Fastest model for high-volume, real-time tasks

      - `"claude-sonnet-5-5"`

        Efficient model for coding and agents

      - `"claude-opus-5-5"`

        Powerful intelligence for coding, knowledge work, and long-running agents

      - `"claude-fable-5-1"`

        Frontier intelligence for ambitious tasks across coding, scientific discovery, and enterprise workflows

      - `"claude-sonnet-5"`

        Efficient model for coding and agents

      - `"claude-fable-5"`

        Next generation of intelligence for the hardest knowledge work and coding problems

      - `"claude-opus-5"`

        Powerful intelligence for long-running agents and coding

      - `"claude-opus-4-8"`

        Powerful intelligence for long-running agents and coding

      - `"claude-opus-4-7"`

        Powerful intelligence for long-running agents and coding

      - `"claude-opus-4-6"`

        Powerful intelligence for long-running agents and coding

      - `"claude-sonnet-4-6"`

        Best combination of speed and intelligence

      - `"claude-haiku-4-5"`

      - `"claude-haiku-4-5-20251001"`

      - `"claude-opus-4-5"`

        **Deprecated**: Will reach end-of-life on January 22, 2027. Please migrate to claude-opus-5-5. Visit https://docs.anthropic.com/en/docs/resources/model-deprecations for more information.

        Powerful intelligence for long-running agents and coding

      - `"claude-opus-4-5-20251101"`

        **Deprecated**: Will reach end-of-life on January 22, 2027. Please migrate to claude-opus-5-5. Visit https://docs.anthropic.com/en/docs/resources/model-deprecations for more information.

        Powerful intelligence for long-running agents and coding

      - `string`

    - `effort: optional BetaManagedAgentsEffortLow or BetaManagedAgentsEffortMedium or BetaManagedAgentsEffortHigh or 2 more`

      How hard Claude works on each inference call. One of `low`, `medium`, `high`, `xhigh`, `max`. Always present; resolved to the per-model default at save time when not supplied.

      - `BetaManagedAgentsEffortLow object`

        Low effort. Favors latency over reasoning depth.

        - `type: "low"`

      - `BetaManagedAgentsEffortMedium object`

        Medium effort. Balances latency and reasoning depth.

        - `type: "medium"`

      - `BetaManagedAgentsEffortHigh object`

        High effort. Favors reasoning depth.

        - `type: "high"`

      - `BetaManagedAgentsEffortXHigh object`

        Extra-high effort. Not all models accept this level.

        - `type: "xhigh"`

      - `BetaManagedAgentsEffortMax object`

        Maximum effort. Favors reasoning depth over latency.

        - `type: "max"`

    - `inference_geo: optional string`

      Geographic region for model inference. When unset, requests fall through to the workspace's default_inference_geo.

    - `speed: optional "standard" or "fast"`

      Inference speed mode. `fast` provides significantly faster output token generation at premium pricing. Defaults to `standard`. Not all models support `fast`; invalid combinations are rejected at create time.

      - `"standard"`

      - `"fast"`

  - `multiagent: BetaManagedAgentsBedrockMultiagent or null`

    Multiagent orchestration configuration. Null when the agent is single-threaded.

    - `BetaManagedAgentsBedrockMultiagentCoordinator object`

      Resolved coordinator topology with a concrete agent roster.

      - `type: "coordinator"`

      - `agents: array of BetaManagedAgentsBedrockMultiagentRosterEntry`

        Agents the coordinator may spawn as session threads, each resolved to a specific version.

        - `BetaManagedAgentsAgentReference object`

          A resolved agent reference with a concrete version.

          - `type: "agent"`

          - `id: string`

          - `version: number`

            format: int32

  - `name: string`

    Human-readable name of the agent.

  - `resource_arn: string or null`

    ARN of the agent itself, not of an IAM role. It never changes. Null for an agent that was created without one.

    maxLength: 512

  - `skills: array of BetaManagedAgentsSandboxSkill`

    Folders of skills available to the agent.

    - `BetaManagedAgentsSandboxPathSkill object`

      A folder in the session's sandbox that contains skills, as returned in API responses.

      - `type: "sandbox_path"`

      - `path: string`

        Absolute path of the folder.

    - `BetaManagedAgentsS3MountSkill object`

      An S3 folder that contains skills, as returned in API responses.

      - `type: "s3_mount"`

      - `mount_path: string`

        Where the folder is mounted in the sandbox.

      - `region: string`

        AWS Region of the bucket.

      - `s3_uri: string`

        The S3 folder, with exactly one trailing `/`. `{session_id}` is returned as written.

  - `system: string or null`

    System prompt. Null until set.

  - `tools: array of BetaManagedAgentsBedrockAgentTool`

    Tool configurations available to the agent, with every default filled in.

    - `BetaManagedAgentsAgentToolset20260401 object`

      - `type: "agent_toolset_20260401"`

      - `configs: array of BetaManagedAgentsAgentToolConfig`

        - `BetaManagedAgentsBashToolConfig object`

          Configuration for the bash tool.

          - `type: "bash"`

          - `enabled: boolean`

          - `name: "bash"`

          - `permission_policy: BetaManagedAgentsAlwaysAllowPolicy or BetaManagedAgentsAlwaysAskPolicy or BetaManagedAgentsAutoPolicy`

            Permission policy for tool execution.

            - `BetaManagedAgentsAlwaysAllowPolicy object`

              Tool calls are automatically approved without user confirmation.

              - `type: "always_allow"`

            - `BetaManagedAgentsAlwaysAskPolicy object`

              Tool calls require user confirmation before execution.

              - `type: "always_ask"`

            - `BetaManagedAgentsAutoPolicy object`

              The server decides each tool call individually: it judges, from the tool, its input, and the session content so far, whether the call is safe to execute or high-risk, and evaluates it to allow when judged safe and to deny when judged high-risk. A call the server cannot reach a judgement on evaluates to ask, or for some causes to deny, for example when the organization is out of credits or has reached a spend limit.

              - `type: "auto"`

        - `BetaManagedAgentsEditToolConfig object`

          Configuration for the edit tool.

          - `type: "edit"`

          - `enabled: boolean`

          - `name: "edit"`

          - `permission_policy: BetaManagedAgentsAlwaysAllowPolicy or BetaManagedAgentsAlwaysAskPolicy or BetaManagedAgentsAutoPolicy`

            Permission policy for tool execution.

            - `BetaManagedAgentsAlwaysAllowPolicy object`

              Tool calls are automatically approved without user confirmation.

            - `BetaManagedAgentsAlwaysAskPolicy object`

              Tool calls require user confirmation before execution.

            - `BetaManagedAgentsAutoPolicy object`

              The server decides each tool call individually: it judges, from the tool, its input, and the session content so far, whether the call is safe to execute or high-risk, and evaluates it to allow when judged safe and to deny when judged high-risk. A call the server cannot reach a judgement on evaluates to ask, or for some causes to deny, for example when the organization is out of credits or has reached a spend limit.

        - `BetaManagedAgentsReadToolConfig object`

          Configuration for the read tool.

          - `type: "read"`

          - `enabled: boolean`

          - `name: "read"`

          - `permission_policy: BetaManagedAgentsAlwaysAllowPolicy or BetaManagedAgentsAlwaysAskPolicy or BetaManagedAgentsAutoPolicy`

            Permission policy for tool execution.

            - `BetaManagedAgentsAlwaysAllowPolicy object`

              Tool calls are automatically approved without user confirmation.

            - `BetaManagedAgentsAlwaysAskPolicy object`

              Tool calls require user confirmation before execution.

            - `BetaManagedAgentsAutoPolicy object`

              The server decides each tool call individually: it judges, from the tool, its input, and the session content so far, whether the call is safe to execute or high-risk, and evaluates it to allow when judged safe and to deny when judged high-risk. A call the server cannot reach a judgement on evaluates to ask, or for some causes to deny, for example when the organization is out of credits or has reached a spend limit.

        - `BetaManagedAgentsWriteToolConfig object`

          Configuration for the write tool.

          - `type: "write"`

          - `enabled: boolean`

          - `name: "write"`

          - `permission_policy: BetaManagedAgentsAlwaysAllowPolicy or BetaManagedAgentsAlwaysAskPolicy or BetaManagedAgentsAutoPolicy`

            Permission policy for tool execution.

            - `BetaManagedAgentsAlwaysAllowPolicy object`

              Tool calls are automatically approved without user confirmation.

            - `BetaManagedAgentsAlwaysAskPolicy object`

              Tool calls require user confirmation before execution.

            - `BetaManagedAgentsAutoPolicy object`

              The server decides each tool call individually: it judges, from the tool, its input, and the session content so far, whether the call is safe to execute or high-risk, and evaluates it to allow when judged safe and to deny when judged high-risk. A call the server cannot reach a judgement on evaluates to ask, or for some causes to deny, for example when the organization is out of credits or has reached a spend limit.

        - `BetaManagedAgentsGlobToolConfig object`

          Configuration for the glob tool.

          - `type: "glob"`

          - `enabled: boolean`

          - `name: "glob"`

          - `permission_policy: BetaManagedAgentsAlwaysAllowPolicy or BetaManagedAgentsAlwaysAskPolicy or BetaManagedAgentsAutoPolicy`

            Permission policy for tool execution.

            - `BetaManagedAgentsAlwaysAllowPolicy object`

              Tool calls are automatically approved without user confirmation.

            - `BetaManagedAgentsAlwaysAskPolicy object`

              Tool calls require user confirmation before execution.

            - `BetaManagedAgentsAutoPolicy object`

              The server decides each tool call individually: it judges, from the tool, its input, and the session content so far, whether the call is safe to execute or high-risk, and evaluates it to allow when judged safe and to deny when judged high-risk. A call the server cannot reach a judgement on evaluates to ask, or for some causes to deny, for example when the organization is out of credits or has reached a spend limit.

        - `BetaManagedAgentsGrepToolConfig object`

          Configuration for the grep tool.

          - `type: "grep"`

          - `enabled: boolean`

          - `name: "grep"`

          - `permission_policy: BetaManagedAgentsAlwaysAllowPolicy or BetaManagedAgentsAlwaysAskPolicy or BetaManagedAgentsAutoPolicy`

            Permission policy for tool execution.

            - `BetaManagedAgentsAlwaysAllowPolicy object`

              Tool calls are automatically approved without user confirmation.

            - `BetaManagedAgentsAlwaysAskPolicy object`

              Tool calls require user confirmation before execution.

            - `BetaManagedAgentsAutoPolicy object`

              The server decides each tool call individually: it judges, from the tool, its input, and the session content so far, whether the call is safe to execute or high-risk, and evaluates it to allow when judged safe and to deny when judged high-risk. A call the server cannot reach a judgement on evaluates to ask, or for some causes to deny, for example when the organization is out of credits or has reached a spend limit.

        - `BetaManagedAgentsWebFetchToolConfig object`

          Configuration for the web_fetch tool.

          - `type: "web_fetch"`

          - `enabled: boolean`

          - `name: "web_fetch"`

          - `permission_policy: BetaManagedAgentsAlwaysAllowPolicy or BetaManagedAgentsAlwaysAskPolicy or BetaManagedAgentsAutoPolicy`

            Permission policy for tool execution.

            - `BetaManagedAgentsAlwaysAllowPolicy object`

              Tool calls are automatically approved without user confirmation.

            - `BetaManagedAgentsAlwaysAskPolicy object`

              Tool calls require user confirmation before execution.

            - `BetaManagedAgentsAutoPolicy object`

              The server decides each tool call individually: it judges, from the tool, its input, and the session content so far, whether the call is safe to execute or high-risk, and evaluates it to allow when judged safe and to deny when judged high-risk. A call the server cannot reach a judgement on evaluates to ask, or for some causes to deny, for example when the organization is out of credits or has reached a spend limit.

          - `url_sources: BetaManagedAgentsWebFetchURLSources or null`

            Which sources contribute URLs the tool may fetch, always in the object form. Null when not set, which allows every source.

            - `client_tool_results: BetaManagedAgentsWebFetchURLSourceToolFilter or null`

              Which custom tools' results contribute URLs that may be fetched. Null when not set, which allows every custom tool's results.

              - `BetaManagedAgentsWebFetchURLSourceAll object`

                Every URL from this source may be fetched. This is the default.

                - `type: "all"`

              - `BetaManagedAgentsWebFetchURLSourceNone object`

                This source contributes no URLs that may be fetched.

                - `type: "none"`

              - `BetaManagedAgentsWebFetchURLSourceOnly object`

                Only the named tools' results contribute URLs that may be fetched.

                - `type: "only"`

                - `tools: array of BetaManagedAgentsWebFetchURLSourceToolReference`

                  The tools whose results contribute. Between 1 and 128 entries, each with a different name. An empty list is rejected; use "none" to allow no tool's results.

                  - `type: "tool_reference"`

                    Must be "tool_reference".

                  - `name: string`

                    Name of the tool. Compared exactly, so upper and lower case letters are different.

                    minLength: 1, maxLength: 128

              - `BetaManagedAgentsWebFetchURLSourceExcept object`

                Every tool's results contribute URLs that may be fetched, except the named tools' results.

                - `type: "except"`

                - `tools: array of BetaManagedAgentsWebFetchURLSourceToolReference`

                  The tools whose results do not contribute. Between 1 and 128 entries, each with a different name. An empty list is rejected; use "all" to leave out no tool's results.

                  - `type: "tool_reference"`

                    Must be "tool_reference".

                  - `name: string`

                    Name of the tool. Compared exactly, so upper and lower case letters are different.

                    minLength: 1, maxLength: 128

            - `server_tool_results: BetaManagedAgentsWebFetchURLSourceToolFilter or null`

              Which of the web_search and web_fetch tools' results contribute URLs that may be fetched. Null when not set, which allows both.

            - `user_input: BetaManagedAgentsWebFetchURLSourceUserInput or null`

              Whether URLs in the text of user messages may be fetched. Null when not set, which allows them.

              - `BetaManagedAgentsWebFetchURLSourceAll object`

                Every URL from this source may be fetched. This is the default.

              - `BetaManagedAgentsWebFetchURLSourceNone object`

                This source contributes no URLs that may be fetched.

          - `allowed_domains: optional array of string`

          - `blocked_domains: optional array of string`

          - `max_content_tokens: optional number or null`

            format: int32

        - `BetaManagedAgentsWebSearchToolConfig object`

          Configuration for the web_search tool.

          - `type: "web_search"`

          - `enabled: boolean`

          - `name: "web_search"`

          - `permission_policy: BetaManagedAgentsAlwaysAllowPolicy or BetaManagedAgentsAlwaysAskPolicy or BetaManagedAgentsAutoPolicy`

            Permission policy for tool execution.

            - `BetaManagedAgentsAlwaysAllowPolicy object`

              Tool calls are automatically approved without user confirmation.

            - `BetaManagedAgentsAlwaysAskPolicy object`

              Tool calls require user confirmation before execution.

            - `BetaManagedAgentsAutoPolicy object`

              The server decides each tool call individually: it judges, from the tool, its input, and the session content so far, whether the call is safe to execute or high-risk, and evaluates it to allow when judged safe and to deny when judged high-risk. A call the server cannot reach a judgement on evaluates to ask, or for some causes to deny, for example when the organization is out of credits or has reached a spend limit.

          - `allowed_domains: optional array of string`

          - `blocked_domains: optional array of string`

          - `user_location: optional BetaManagedAgentsUserLocation or null`

            Approximate user location for search result localization.

            - `type: "approximate"`

              Location precision. Only "approximate" is supported.

            - `city: optional string or null`

              City name.

              minLength: 1, maxLength: 255

            - `country: optional string or null`

              Two-letter ISO 3166-1 country code, uppercase.

              pattern: ^[A-Z]{2}$

            - `region: optional string or null`

              Region or state name.

              minLength: 1, maxLength: 255

            - `timezone: optional string or null`

              IANA timezone identifier, e.g. "America/Los_Angeles".

              minLength: 1, maxLength: 255

      - `default_config: BetaManagedAgentsAgentToolsetDefaultConfig`

        Resolved default configuration for agent tools.

        - `enabled: boolean`

        - `permission_policy: BetaManagedAgentsAlwaysAllowPolicy or BetaManagedAgentsAlwaysAskPolicy or BetaManagedAgentsAutoPolicy`

          Permission policy for tool execution.

          - `BetaManagedAgentsAlwaysAllowPolicy object`

            Tool calls are automatically approved without user confirmation.

          - `BetaManagedAgentsAlwaysAskPolicy object`

            Tool calls require user confirmation before execution.

          - `BetaManagedAgentsAutoPolicy object`

            The server decides each tool call individually: it judges, from the tool, its input, and the session content so far, whether the call is safe to execute or high-risk, and evaluates it to allow when judged safe and to deny when judged high-risk. A call the server cannot reach a judgement on evaluates to ask, or for some causes to deny, for example when the organization is out of credits or has reached a spend limit.

    - `BetaManagedAgentsMCPToolset object`

      - `type: "mcp_toolset"`

      - `configs: array of BetaManagedAgentsMCPToolConfig`

        - `enabled: boolean`

        - `name: string`

        - `permission_policy: BetaManagedAgentsAlwaysAllowPolicy or BetaManagedAgentsAlwaysAskPolicy or BetaManagedAgentsAutoPolicy`

          Permission policy for tool execution.

          - `BetaManagedAgentsAlwaysAllowPolicy object`

            Tool calls are automatically approved without user confirmation.

          - `BetaManagedAgentsAlwaysAskPolicy object`

            Tool calls require user confirmation before execution.

          - `BetaManagedAgentsAutoPolicy object`

            The server decides each tool call individually: it judges, from the tool, its input, and the session content so far, whether the call is safe to execute or high-risk, and evaluates it to allow when judged safe and to deny when judged high-risk. A call the server cannot reach a judgement on evaluates to ask, or for some causes to deny, for example when the organization is out of credits or has reached a spend limit.

      - `default_config: BetaManagedAgentsMCPToolsetDefaultConfig`

        Resolved default configuration for all tools from an MCP server.

        - `enabled: boolean`

        - `permission_policy: BetaManagedAgentsAlwaysAllowPolicy or BetaManagedAgentsAlwaysAskPolicy or BetaManagedAgentsAutoPolicy`

          Permission policy for tool execution.

          - `BetaManagedAgentsAlwaysAllowPolicy object`

            Tool calls are automatically approved without user confirmation.

          - `BetaManagedAgentsAlwaysAskPolicy object`

            Tool calls require user confirmation before execution.

          - `BetaManagedAgentsAutoPolicy object`

            The server decides each tool call individually: it judges, from the tool, its input, and the session content so far, whether the call is safe to execute or high-risk, and evaluates it to allow when judged safe and to deny when judged high-risk. A call the server cannot reach a judgement on evaluates to ask, or for some causes to deny, for example when the organization is out of credits or has reached a spend limit.

      - `mcp_server_name: string`

    - `BetaManagedAgentsCustomTool object`

      A custom tool as returned in API responses.

      - `type: "custom"`

      - `description: string`

      - `input_schema: BetaManagedAgentsCustomToolInputSchema`

        JSON Schema for custom tool input parameters.

        - `type: "object"`

        - `properties: optional map[unknown] or null`

        - `required: optional array of string or null`

      - `name: string`

      - `permission_policy: optional BetaManagedAgentsAlwaysAllowPolicy or BetaManagedAgentsAlwaysAskPolicy or BetaManagedAgentsAutoPolicy`

        Permission policy for this tool. Can be absent when none was set, which means always_allow.

        - `BetaManagedAgentsAlwaysAllowPolicy object`

          Tool calls are automatically approved without user confirmation.

        - `BetaManagedAgentsAlwaysAskPolicy object`

          Tool calls require user confirmation before execution.

        - `BetaManagedAgentsAutoPolicy object`

          The server decides each tool call individually: it judges, from the tool, its input, and the session content so far, whether the call is safe to execute or high-risk, and evaluates it to allow when judged safe and to deny when judged high-risk. A call the server cannot reach a judgement on evaluates to ask, or for some causes to deny, for example when the organization is out of credits or has reached a spend limit.

    - `BetaManagedAgentsMemoryToolset20261030 object`

      The memory toolset of an agent, with every default filled in.

      - `type: "memory_toolset_20261030"`

      - `configs: array of BetaManagedAgentsMemoryToolConfig`

        The entries the request sent, in its order. Empty if it sent none.

        - `type: BetaManagedAgentsMemoryToolName`

          The same value as `name`.

          - `"memory_list"`

          - `"memory_read"`

          - `"memory_search"`

          - `"memory_write"`

          - `"memory_str_replace"`

          - `"memory_append"`

          - `"memory_delete"`

        - `enabled: boolean`

        - `name: BetaManagedAgentsMemoryToolName`

          Memory tool identifier. `memory_list`, `memory_read` and `memory_search` read. `memory_write`, `memory_str_replace`, `memory_append` and `memory_delete` write.

        - `permission_policy: BetaManagedAgentsAlwaysAllowPolicy or BetaManagedAgentsAlwaysAskPolicy or BetaManagedAgentsAutoPolicy`

          Permission policy for tool execution.

          - `BetaManagedAgentsAlwaysAllowPolicy object`

            Tool calls are automatically approved without user confirmation.

          - `BetaManagedAgentsAlwaysAskPolicy object`

            Tool calls require user confirmation before execution.

          - `BetaManagedAgentsAutoPolicy object`

            The server decides each tool call individually: it judges, from the tool, its input, and the session content so far, whether the call is safe to execute or high-risk, and evaluates it to allow when judged safe and to deny when judged high-risk. A call the server cannot reach a judgement on evaluates to ask, or for some causes to deny, for example when the organization is out of credits or has reached a spend limit.

      - `default_config: BetaManagedAgentsAgentToolsetDefaultConfig`

        Resolved default configuration for agent tools.

  - `updated_at: string`

    When this version was written.

    format: date-time

  - `version: number`

    The agent's current version. Starts at 1 and increments when an update changes the agent.

    format: int32

  - `execution_identity: optional BetaManagedAgentsBedrockExecutionIdentity or null`

    The IAM role that a session of this agent can take when its create-session request names no role (see the text of `execution_identity` on create session), as an object: `{"type": "aws_role", "role_arn": "<role ARN>"}`. This field does not limit the roles of the agent's sessions: a create-session request can name another role. It is not the execution role of the session's sandbox. This field is null only for an agent that was stored with no role, which no request can create.

    - `BetaManagedAgentsAWSRoleExecutionIdentity object`

      An AWS IAM role principal as returned in API responses.

      - `type: "aws_role"`

      - `role_arn: string`

        The IAM role's ARN.

### Example

```bash
curl https://bedrock.$AWS_REGION.amazonaws.com/anthropic/v1/agents/$AGENT_ID \
    -H 'Content-Type: application/json' \
    -H 'anthropic-version: 2026-10-21' \
    -H 'anthropic-beta: managed-agents-2026-04-01' \
    --aws-sigv4 "aws:amz:$AWS_REGION:bedrock" \
    --user "$AWS_ACCESS_KEY_ID:$AWS_SECRET_ACCESS_KEY" \
    -H "x-amz-security-token: $AWS_SESSION_TOKEN" \
    -d '{
          "system": "You are a general-purpose agent that can research, write code, run commands, and use connected tools to complete the user'\''s task end to end.",
          "version": 1
        }'
```

#### Response (200)

```json
{
  "id": "agent_011CZkYpogX7uDKUyvBTophP",
  "archived_at": null,
  "created_at": "2026-03-15T10:00:00Z",
  "created_by": {
    "arn": "arn:aws:iam::111122223333:role/ExampleRole",
    "role_id": "AROAEXAMPLEID",
    "type": "role_actor"
  },
  "description": "A general-purpose starter agent.",
  "mcp_servers": [
    {
      "gateway_arn": "arn:aws:bedrock-agentcore:us-east-1:111122223333:gateway/example-gateway-a1b2c3d4e5",
      "name": "example-mcp",
      "type": "aws_agentcore_gateway"
    }
  ],
  "metadata": {
    "foo": "bar"
  },
  "model": {
    "id": "us.anthropic.claude-sonnet-5-5",
    "effort": {
      "type": "low"
    },
    "inference_geo": "inference_geo",
    "speed": "standard"
  },
  "multiagent": null,
  "name": "My First Agent",
  "resource_arn": null,
  "skills": [
    {
      "path": "/workspace/skills",
      "type": "sandbox_path"
    }
  ],
  "system": "You are a general-purpose agent that can research, write code, run commands, and use connected tools to complete the user's task end to end.",
  "tools": [
    {
      "configs": [],
      "default_config": {
        "enabled": true,
        "permission_policy": {
          "type": "always_ask"
        }
      },
      "type": "agent_toolset_20260401"
    },
    {
      "configs": [],
      "default_config": {
        "enabled": true,
        "permission_policy": {
          "type": "always_ask"
        }
      },
      "mcp_server_name": "example-mcp",
      "type": "mcp_toolset"
    }
  ],
  "type": "agent",
  "updated_at": "2026-03-15T10:00:00Z",
  "version": 1,
  "execution_identity": {
    "role_arn": "arn:aws:iam::111122223333:role/ExampleAgentRole",
    "type": "aws_role"
  }
}
```

## Archive Agent

**POST** `/anthropic/v1/agents/{agent_id}/archive`

Archive Agent

### Path parameters

- `agent_id: string`

  Unique identifier of the agent to archive.

### Headers

- `"anthropic-version": optional string`

  The version of the Claude API you want to use.

  Read more about versioning and our version history [here](https://platform.claude.com/docs/en/api/versioning?sdk=http).

- `"anthropic-beta": optional array of AnthropicBeta`

  This endpoint is in beta: requests must send `managed-agents-2026-04-01` in this header.

  - `string`

  - `"computer-use-2024-10-22"`

  - `"computer-use-2025-01-24"`

  - `"output-128k-2025-02-19"`

  - `"mcp-client-2025-04-04"`

  - `"mcp-client-2025-11-20"`

  - `"dev-full-thinking-2025-05-14"`

  - `"interleaved-thinking-2025-05-14"`

  - `"code-execution-2025-05-22"`

  - `"context-1m-2025-08-07"`

  - `"context-management-2025-06-27"`

  - `"model-context-window-exceeded-2025-08-26"`

  - `"fast-mode-2026-02-01"`

  - `"output-300k-2026-03-24"`

  - `"user-profiles-2026-03-24"`

  - `"user-profiles-2026-08-18"`

  - `"user-profiles-2026-09-04"`

  - `"advisor-tool-2026-03-01"`

  - `"managed-agents-2026-04-01"`

  - `"dreaming-2026-04-21"`

  - `"thinking-token-count-2026-05-13"`

  - `"server-side-fallback-2026-06-01"`

  - `"server-side-fallback-2026-07-01"`

  - `"fallback-credit-2026-06-01"`

  - `"fallback-credit-2026-07-01"`

  - `"agent-memory-2026-07-22"`

  - `"mid-conversation-tool-changes-2026-07-01"`

  - `"compact-2026-01-12"`

  - `"computer-use-2025-11-24"`

  - `"mcp-tunnels-2026-06-22"`

  - `"structured-outputs-2025-11-13"`

  - `"task-budgets-2026-03-13"`

  - `"thinking-display-updates-2026-08-18"`

  - `"mid-conversation-output-config-2026-07-01"`

  - `"thinking-binding-controls-2026-08-01"`

  - `"mid-conversation-system-clear-at-2026-08-21"`

  - `"compact-2026-09-04"`

  - `"inline-tools-2026-09-15"`

  - `"mcp-client-2026-09-15"`

  - `"ce-plugins-2026-09-01"`

  - `"spend-limit-reads-2026-09-26"`

  - `"telemetry-destinations-2026-08-11"`

  - `"webhooks-2026-10-07"`

  - `"admin-user-sign-out-2026-10-08"`

  - `"message-threads-2026-08-12"`

  - `"analytics-usage-cost-2026-08-24"`

  - `"experimental-claude-tag-2026-10-21"`

  - `"admin-ip-allowlist-2026-10-22"`

  - `"ce-claude-code-managed-settings-2026-10-06"`

  - `"ce-connectors-2026-09-16"`

  - `"ce-project-tags-2026-10-09"`

  - `"efs-2026-10-01"`

  - `"google-managed-data-controls-2026-09-01"`

  - `"mcp-client-2026-11-21"`

  - `"platform-efs-attestation-2026-11-05"`

  - `"resumption-2026-10-08"`

  - `"thinking-display-titles-2026-12-01"`

  - `"user-profiles-billing-2026-10-01"`

### Returns

- `BetaManagedAgentsBedrockAgent object`

  A Managed Agents `agent` on Amazon Bedrock.

  - `type: "agent"`

  - `id: string`

    Unique identifier of the agent.

    pattern: ^agent_(local_)?01[1-9A-HJ-NP-Za-km-z]{22}$

  - `archived_at: string or null`

    When the agent was archived. Null if not archived.

    format: date-time

  - `created_at: string`

    When version 1 was created. The same on every version.

    format: date-time

  - `created_by: BetaManagedAgentsCallerIdentity or null`

    The caller that created the agent. The same on every version. Null when no creator was recorded.

    - `BetaManagedAgentsPersonActor object`

      A person who signed in through an identity provider.

      - `type: "person_actor"`

      - `issuer: string`

        The person's identity provider.

        maxLength: 512

      - `subject: string`

        The person's subject at that identity provider.

        maxLength: 1024

    - `BetaManagedAgentsRoleActor object`

      An IAM role.

      - `type: "role_actor"`

      - `arn: string`

        The IAM role's ARN.

        maxLength: 768

      - `role_id: string`

        The IAM role's unique ID.

        maxLength: 128

    - `BetaManagedAgentsIAMUserActor object`

      An IAM user.

      - `type: "iam_user_actor"`

      - `arn: string`

        The IAM user's ARN at the time of the request. Renaming the user changes its ARN and not its ID.

        maxLength: 768

      - `iam_user_id: string`

        The IAM user's unique ID.

        maxLength: 128

    - `BetaManagedAgentsRootUserActor object`

      The root user of an AWS account.

      - `type: "root_user_actor"`

      - `arn: string`

        The root user's ARN.

        maxLength: 768

  - `description: string or null`

    Description of what the agent does. Null until set.

  - `mcp_servers: array of BetaManagedAgentsGatewayMCPServer`

    MCP servers the agent connects to.

    - `BetaManagedAgentsAWSAgentCoreGatewayMCPServer object`

      MCP server connection through an Amazon Bedrock AgentCore gateway as returned in API responses.

      - `type: "aws_agentcore_gateway"`

      - `gateway_arn: string`

        ARN of the gateway.

      - `name: string`

        Unique name of this server, referenced by mcp_toolset configurations.

  - `metadata: map[string]`

    Arbitrary key-value metadata.

  - `model: BetaManagedAgentsModelConfig`

    Model the agent uses.

    - `id: BetaManagedAgentsModel`

      The model that will power your agent.

      See [models](https://docs.anthropic.com/en/docs/models-overview) for additional details and options.

      - `"claude-opus-5-6"`

        Powerful intelligence for coding, knowledge work, and long-running agents

      - `"claude-sonnet-5-6"`

        Efficient model for coding and agents

      - `"claude-fable-5-2"`

        Built for the most ambitious work in coding, enterprise workflows, and the sciences

      - `"claude-haiku-5-5"`

        Fastest model for high-volume, real-time tasks

      - `"claude-sonnet-5-5"`

        Efficient model for coding and agents

      - `"claude-opus-5-5"`

        Powerful intelligence for coding, knowledge work, and long-running agents

      - `"claude-fable-5-1"`

        Frontier intelligence for ambitious tasks across coding, scientific discovery, and enterprise workflows

      - `"claude-sonnet-5"`

        Efficient model for coding and agents

      - `"claude-fable-5"`

        Next generation of intelligence for the hardest knowledge work and coding problems

      - `"claude-opus-5"`

        Powerful intelligence for long-running agents and coding

      - `"claude-opus-4-8"`

        Powerful intelligence for long-running agents and coding

      - `"claude-opus-4-7"`

        Powerful intelligence for long-running agents and coding

      - `"claude-opus-4-6"`

        Powerful intelligence for long-running agents and coding

      - `"claude-sonnet-4-6"`

        Best combination of speed and intelligence

      - `"claude-haiku-4-5"`

      - `"claude-haiku-4-5-20251001"`

      - `"claude-opus-4-5"`

        **Deprecated**: Will reach end-of-life on January 22, 2027. Please migrate to claude-opus-5-5. Visit https://docs.anthropic.com/en/docs/resources/model-deprecations for more information.

        Powerful intelligence for long-running agents and coding

      - `"claude-opus-4-5-20251101"`

        **Deprecated**: Will reach end-of-life on January 22, 2027. Please migrate to claude-opus-5-5. Visit https://docs.anthropic.com/en/docs/resources/model-deprecations for more information.

        Powerful intelligence for long-running agents and coding

      - `string`

    - `effort: optional BetaManagedAgentsEffortLow or BetaManagedAgentsEffortMedium or BetaManagedAgentsEffortHigh or 2 more`

      How hard Claude works on each inference call. One of `low`, `medium`, `high`, `xhigh`, `max`. Always present; resolved to the per-model default at save time when not supplied.

      - `BetaManagedAgentsEffortLow object`

        Low effort. Favors latency over reasoning depth.

        - `type: "low"`

      - `BetaManagedAgentsEffortMedium object`

        Medium effort. Balances latency and reasoning depth.

        - `type: "medium"`

      - `BetaManagedAgentsEffortHigh object`

        High effort. Favors reasoning depth.

        - `type: "high"`

      - `BetaManagedAgentsEffortXHigh object`

        Extra-high effort. Not all models accept this level.

        - `type: "xhigh"`

      - `BetaManagedAgentsEffortMax object`

        Maximum effort. Favors reasoning depth over latency.

        - `type: "max"`

    - `inference_geo: optional string`

      Geographic region for model inference. When unset, requests fall through to the workspace's default_inference_geo.

    - `speed: optional "standard" or "fast"`

      Inference speed mode. `fast` provides significantly faster output token generation at premium pricing. Defaults to `standard`. Not all models support `fast`; invalid combinations are rejected at create time.

      - `"standard"`

      - `"fast"`

  - `multiagent: BetaManagedAgentsBedrockMultiagent or null`

    Multiagent orchestration configuration. Null when the agent is single-threaded.

    - `BetaManagedAgentsBedrockMultiagentCoordinator object`

      Resolved coordinator topology with a concrete agent roster.

      - `type: "coordinator"`

      - `agents: array of BetaManagedAgentsBedrockMultiagentRosterEntry`

        Agents the coordinator may spawn as session threads, each resolved to a specific version.

        - `BetaManagedAgentsAgentReference object`

          A resolved agent reference with a concrete version.

          - `type: "agent"`

          - `id: string`

          - `version: number`

            format: int32

  - `name: string`

    Human-readable name of the agent.

  - `resource_arn: string or null`

    ARN of the agent itself, not of an IAM role. It never changes. Null for an agent that was created without one.

    maxLength: 512

  - `skills: array of BetaManagedAgentsSandboxSkill`

    Folders of skills available to the agent.

    - `BetaManagedAgentsSandboxPathSkill object`

      A folder in the session's sandbox that contains skills, as returned in API responses.

      - `type: "sandbox_path"`

      - `path: string`

        Absolute path of the folder.

    - `BetaManagedAgentsS3MountSkill object`

      An S3 folder that contains skills, as returned in API responses.

      - `type: "s3_mount"`

      - `mount_path: string`

        Where the folder is mounted in the sandbox.

      - `region: string`

        AWS Region of the bucket.

      - `s3_uri: string`

        The S3 folder, with exactly one trailing `/`. `{session_id}` is returned as written.

  - `system: string or null`

    System prompt. Null until set.

  - `tools: array of BetaManagedAgentsBedrockAgentTool`

    Tool configurations available to the agent, with every default filled in.

    - `BetaManagedAgentsAgentToolset20260401 object`

      - `type: "agent_toolset_20260401"`

      - `configs: array of BetaManagedAgentsAgentToolConfig`

        - `BetaManagedAgentsBashToolConfig object`

          Configuration for the bash tool.

          - `type: "bash"`

          - `enabled: boolean`

          - `name: "bash"`

          - `permission_policy: BetaManagedAgentsAlwaysAllowPolicy or BetaManagedAgentsAlwaysAskPolicy or BetaManagedAgentsAutoPolicy`

            Permission policy for tool execution.

            - `BetaManagedAgentsAlwaysAllowPolicy object`

              Tool calls are automatically approved without user confirmation.

              - `type: "always_allow"`

            - `BetaManagedAgentsAlwaysAskPolicy object`

              Tool calls require user confirmation before execution.

              - `type: "always_ask"`

            - `BetaManagedAgentsAutoPolicy object`

              The server decides each tool call individually: it judges, from the tool, its input, and the session content so far, whether the call is safe to execute or high-risk, and evaluates it to allow when judged safe and to deny when judged high-risk. A call the server cannot reach a judgement on evaluates to ask, or for some causes to deny, for example when the organization is out of credits or has reached a spend limit.

              - `type: "auto"`

        - `BetaManagedAgentsEditToolConfig object`

          Configuration for the edit tool.

          - `type: "edit"`

          - `enabled: boolean`

          - `name: "edit"`

          - `permission_policy: BetaManagedAgentsAlwaysAllowPolicy or BetaManagedAgentsAlwaysAskPolicy or BetaManagedAgentsAutoPolicy`

            Permission policy for tool execution.

            - `BetaManagedAgentsAlwaysAllowPolicy object`

              Tool calls are automatically approved without user confirmation.

            - `BetaManagedAgentsAlwaysAskPolicy object`

              Tool calls require user confirmation before execution.

            - `BetaManagedAgentsAutoPolicy object`

              The server decides each tool call individually: it judges, from the tool, its input, and the session content so far, whether the call is safe to execute or high-risk, and evaluates it to allow when judged safe and to deny when judged high-risk. A call the server cannot reach a judgement on evaluates to ask, or for some causes to deny, for example when the organization is out of credits or has reached a spend limit.

        - `BetaManagedAgentsReadToolConfig object`

          Configuration for the read tool.

          - `type: "read"`

          - `enabled: boolean`

          - `name: "read"`

          - `permission_policy: BetaManagedAgentsAlwaysAllowPolicy or BetaManagedAgentsAlwaysAskPolicy or BetaManagedAgentsAutoPolicy`

            Permission policy for tool execution.

            - `BetaManagedAgentsAlwaysAllowPolicy object`

              Tool calls are automatically approved without user confirmation.

            - `BetaManagedAgentsAlwaysAskPolicy object`

              Tool calls require user confirmation before execution.

            - `BetaManagedAgentsAutoPolicy object`

              The server decides each tool call individually: it judges, from the tool, its input, and the session content so far, whether the call is safe to execute or high-risk, and evaluates it to allow when judged safe and to deny when judged high-risk. A call the server cannot reach a judgement on evaluates to ask, or for some causes to deny, for example when the organization is out of credits or has reached a spend limit.

        - `BetaManagedAgentsWriteToolConfig object`

          Configuration for the write tool.

          - `type: "write"`

          - `enabled: boolean`

          - `name: "write"`

          - `permission_policy: BetaManagedAgentsAlwaysAllowPolicy or BetaManagedAgentsAlwaysAskPolicy or BetaManagedAgentsAutoPolicy`

            Permission policy for tool execution.

            - `BetaManagedAgentsAlwaysAllowPolicy object`

              Tool calls are automatically approved without user confirmation.

            - `BetaManagedAgentsAlwaysAskPolicy object`

              Tool calls require user confirmation before execution.

            - `BetaManagedAgentsAutoPolicy object`

              The server decides each tool call individually: it judges, from the tool, its input, and the session content so far, whether the call is safe to execute or high-risk, and evaluates it to allow when judged safe and to deny when judged high-risk. A call the server cannot reach a judgement on evaluates to ask, or for some causes to deny, for example when the organization is out of credits or has reached a spend limit.

        - `BetaManagedAgentsGlobToolConfig object`

          Configuration for the glob tool.

          - `type: "glob"`

          - `enabled: boolean`

          - `name: "glob"`

          - `permission_policy: BetaManagedAgentsAlwaysAllowPolicy or BetaManagedAgentsAlwaysAskPolicy or BetaManagedAgentsAutoPolicy`

            Permission policy for tool execution.

            - `BetaManagedAgentsAlwaysAllowPolicy object`

              Tool calls are automatically approved without user confirmation.

            - `BetaManagedAgentsAlwaysAskPolicy object`

              Tool calls require user confirmation before execution.

            - `BetaManagedAgentsAutoPolicy object`

              The server decides each tool call individually: it judges, from the tool, its input, and the session content so far, whether the call is safe to execute or high-risk, and evaluates it to allow when judged safe and to deny when judged high-risk. A call the server cannot reach a judgement on evaluates to ask, or for some causes to deny, for example when the organization is out of credits or has reached a spend limit.

        - `BetaManagedAgentsGrepToolConfig object`

          Configuration for the grep tool.

          - `type: "grep"`

          - `enabled: boolean`

          - `name: "grep"`

          - `permission_policy: BetaManagedAgentsAlwaysAllowPolicy or BetaManagedAgentsAlwaysAskPolicy or BetaManagedAgentsAutoPolicy`

            Permission policy for tool execution.

            - `BetaManagedAgentsAlwaysAllowPolicy object`

              Tool calls are automatically approved without user confirmation.

            - `BetaManagedAgentsAlwaysAskPolicy object`

              Tool calls require user confirmation before execution.

            - `BetaManagedAgentsAutoPolicy object`

              The server decides each tool call individually: it judges, from the tool, its input, and the session content so far, whether the call is safe to execute or high-risk, and evaluates it to allow when judged safe and to deny when judged high-risk. A call the server cannot reach a judgement on evaluates to ask, or for some causes to deny, for example when the organization is out of credits or has reached a spend limit.

        - `BetaManagedAgentsWebFetchToolConfig object`

          Configuration for the web_fetch tool.

          - `type: "web_fetch"`

          - `enabled: boolean`

          - `name: "web_fetch"`

          - `permission_policy: BetaManagedAgentsAlwaysAllowPolicy or BetaManagedAgentsAlwaysAskPolicy or BetaManagedAgentsAutoPolicy`

            Permission policy for tool execution.

            - `BetaManagedAgentsAlwaysAllowPolicy object`

              Tool calls are automatically approved without user confirmation.

            - `BetaManagedAgentsAlwaysAskPolicy object`

              Tool calls require user confirmation before execution.

            - `BetaManagedAgentsAutoPolicy object`

              The server decides each tool call individually: it judges, from the tool, its input, and the session content so far, whether the call is safe to execute or high-risk, and evaluates it to allow when judged safe and to deny when judged high-risk. A call the server cannot reach a judgement on evaluates to ask, or for some causes to deny, for example when the organization is out of credits or has reached a spend limit.

          - `url_sources: BetaManagedAgentsWebFetchURLSources or null`

            Which sources contribute URLs the tool may fetch, always in the object form. Null when not set, which allows every source.

            - `client_tool_results: BetaManagedAgentsWebFetchURLSourceToolFilter or null`

              Which custom tools' results contribute URLs that may be fetched. Null when not set, which allows every custom tool's results.

              - `BetaManagedAgentsWebFetchURLSourceAll object`

                Every URL from this source may be fetched. This is the default.

                - `type: "all"`

              - `BetaManagedAgentsWebFetchURLSourceNone object`

                This source contributes no URLs that may be fetched.

                - `type: "none"`

              - `BetaManagedAgentsWebFetchURLSourceOnly object`

                Only the named tools' results contribute URLs that may be fetched.

                - `type: "only"`

                - `tools: array of BetaManagedAgentsWebFetchURLSourceToolReference`

                  The tools whose results contribute. Between 1 and 128 entries, each with a different name. An empty list is rejected; use "none" to allow no tool's results.

                  - `type: "tool_reference"`

                    Must be "tool_reference".

                  - `name: string`

                    Name of the tool. Compared exactly, so upper and lower case letters are different.

                    minLength: 1, maxLength: 128

              - `BetaManagedAgentsWebFetchURLSourceExcept object`

                Every tool's results contribute URLs that may be fetched, except the named tools' results.

                - `type: "except"`

                - `tools: array of BetaManagedAgentsWebFetchURLSourceToolReference`

                  The tools whose results do not contribute. Between 1 and 128 entries, each with a different name. An empty list is rejected; use "all" to leave out no tool's results.

                  - `type: "tool_reference"`

                    Must be "tool_reference".

                  - `name: string`

                    Name of the tool. Compared exactly, so upper and lower case letters are different.

                    minLength: 1, maxLength: 128

            - `server_tool_results: BetaManagedAgentsWebFetchURLSourceToolFilter or null`

              Which of the web_search and web_fetch tools' results contribute URLs that may be fetched. Null when not set, which allows both.

            - `user_input: BetaManagedAgentsWebFetchURLSourceUserInput or null`

              Whether URLs in the text of user messages may be fetched. Null when not set, which allows them.

              - `BetaManagedAgentsWebFetchURLSourceAll object`

                Every URL from this source may be fetched. This is the default.

              - `BetaManagedAgentsWebFetchURLSourceNone object`

                This source contributes no URLs that may be fetched.

          - `allowed_domains: optional array of string`

          - `blocked_domains: optional array of string`

          - `max_content_tokens: optional number or null`

            format: int32

        - `BetaManagedAgentsWebSearchToolConfig object`

          Configuration for the web_search tool.

          - `type: "web_search"`

          - `enabled: boolean`

          - `name: "web_search"`

          - `permission_policy: BetaManagedAgentsAlwaysAllowPolicy or BetaManagedAgentsAlwaysAskPolicy or BetaManagedAgentsAutoPolicy`

            Permission policy for tool execution.

            - `BetaManagedAgentsAlwaysAllowPolicy object`

              Tool calls are automatically approved without user confirmation.

            - `BetaManagedAgentsAlwaysAskPolicy object`

              Tool calls require user confirmation before execution.

            - `BetaManagedAgentsAutoPolicy object`

              The server decides each tool call individually: it judges, from the tool, its input, and the session content so far, whether the call is safe to execute or high-risk, and evaluates it to allow when judged safe and to deny when judged high-risk. A call the server cannot reach a judgement on evaluates to ask, or for some causes to deny, for example when the organization is out of credits or has reached a spend limit.

          - `allowed_domains: optional array of string`

          - `blocked_domains: optional array of string`

          - `user_location: optional BetaManagedAgentsUserLocation or null`

            Approximate user location for search result localization.

            - `type: "approximate"`

              Location precision. Only "approximate" is supported.

            - `city: optional string or null`

              City name.

              minLength: 1, maxLength: 255

            - `country: optional string or null`

              Two-letter ISO 3166-1 country code, uppercase.

              pattern: ^[A-Z]{2}$

            - `region: optional string or null`

              Region or state name.

              minLength: 1, maxLength: 255

            - `timezone: optional string or null`

              IANA timezone identifier, e.g. "America/Los_Angeles".

              minLength: 1, maxLength: 255

      - `default_config: BetaManagedAgentsAgentToolsetDefaultConfig`

        Resolved default configuration for agent tools.

        - `enabled: boolean`

        - `permission_policy: BetaManagedAgentsAlwaysAllowPolicy or BetaManagedAgentsAlwaysAskPolicy or BetaManagedAgentsAutoPolicy`

          Permission policy for tool execution.

          - `BetaManagedAgentsAlwaysAllowPolicy object`

            Tool calls are automatically approved without user confirmation.

          - `BetaManagedAgentsAlwaysAskPolicy object`

            Tool calls require user confirmation before execution.

          - `BetaManagedAgentsAutoPolicy object`

            The server decides each tool call individually: it judges, from the tool, its input, and the session content so far, whether the call is safe to execute or high-risk, and evaluates it to allow when judged safe and to deny when judged high-risk. A call the server cannot reach a judgement on evaluates to ask, or for some causes to deny, for example when the organization is out of credits or has reached a spend limit.

    - `BetaManagedAgentsMCPToolset object`

      - `type: "mcp_toolset"`

      - `configs: array of BetaManagedAgentsMCPToolConfig`

        - `enabled: boolean`

        - `name: string`

        - `permission_policy: BetaManagedAgentsAlwaysAllowPolicy or BetaManagedAgentsAlwaysAskPolicy or BetaManagedAgentsAutoPolicy`

          Permission policy for tool execution.

          - `BetaManagedAgentsAlwaysAllowPolicy object`

            Tool calls are automatically approved without user confirmation.

          - `BetaManagedAgentsAlwaysAskPolicy object`

            Tool calls require user confirmation before execution.

          - `BetaManagedAgentsAutoPolicy object`

            The server decides each tool call individually: it judges, from the tool, its input, and the session content so far, whether the call is safe to execute or high-risk, and evaluates it to allow when judged safe and to deny when judged high-risk. A call the server cannot reach a judgement on evaluates to ask, or for some causes to deny, for example when the organization is out of credits or has reached a spend limit.

      - `default_config: BetaManagedAgentsMCPToolsetDefaultConfig`

        Resolved default configuration for all tools from an MCP server.

        - `enabled: boolean`

        - `permission_policy: BetaManagedAgentsAlwaysAllowPolicy or BetaManagedAgentsAlwaysAskPolicy or BetaManagedAgentsAutoPolicy`

          Permission policy for tool execution.

          - `BetaManagedAgentsAlwaysAllowPolicy object`

            Tool calls are automatically approved without user confirmation.

          - `BetaManagedAgentsAlwaysAskPolicy object`

            Tool calls require user confirmation before execution.

          - `BetaManagedAgentsAutoPolicy object`

            The server decides each tool call individually: it judges, from the tool, its input, and the session content so far, whether the call is safe to execute or high-risk, and evaluates it to allow when judged safe and to deny when judged high-risk. A call the server cannot reach a judgement on evaluates to ask, or for some causes to deny, for example when the organization is out of credits or has reached a spend limit.

      - `mcp_server_name: string`

    - `BetaManagedAgentsCustomTool object`

      A custom tool as returned in API responses.

      - `type: "custom"`

      - `description: string`

      - `input_schema: BetaManagedAgentsCustomToolInputSchema`

        JSON Schema for custom tool input parameters.

        - `type: "object"`

        - `properties: optional map[unknown] or null`

        - `required: optional array of string or null`

      - `name: string`

      - `permission_policy: optional BetaManagedAgentsAlwaysAllowPolicy or BetaManagedAgentsAlwaysAskPolicy or BetaManagedAgentsAutoPolicy`

        Permission policy for this tool. Can be absent when none was set, which means always_allow.

        - `BetaManagedAgentsAlwaysAllowPolicy object`

          Tool calls are automatically approved without user confirmation.

        - `BetaManagedAgentsAlwaysAskPolicy object`

          Tool calls require user confirmation before execution.

        - `BetaManagedAgentsAutoPolicy object`

          The server decides each tool call individually: it judges, from the tool, its input, and the session content so far, whether the call is safe to execute or high-risk, and evaluates it to allow when judged safe and to deny when judged high-risk. A call the server cannot reach a judgement on evaluates to ask, or for some causes to deny, for example when the organization is out of credits or has reached a spend limit.

    - `BetaManagedAgentsMemoryToolset20261030 object`

      The memory toolset of an agent, with every default filled in.

      - `type: "memory_toolset_20261030"`

      - `configs: array of BetaManagedAgentsMemoryToolConfig`

        The entries the request sent, in its order. Empty if it sent none.

        - `type: BetaManagedAgentsMemoryToolName`

          The same value as `name`.

          - `"memory_list"`

          - `"memory_read"`

          - `"memory_search"`

          - `"memory_write"`

          - `"memory_str_replace"`

          - `"memory_append"`

          - `"memory_delete"`

        - `enabled: boolean`

        - `name: BetaManagedAgentsMemoryToolName`

          Memory tool identifier. `memory_list`, `memory_read` and `memory_search` read. `memory_write`, `memory_str_replace`, `memory_append` and `memory_delete` write.

        - `permission_policy: BetaManagedAgentsAlwaysAllowPolicy or BetaManagedAgentsAlwaysAskPolicy or BetaManagedAgentsAutoPolicy`

          Permission policy for tool execution.

          - `BetaManagedAgentsAlwaysAllowPolicy object`

            Tool calls are automatically approved without user confirmation.

          - `BetaManagedAgentsAlwaysAskPolicy object`

            Tool calls require user confirmation before execution.

          - `BetaManagedAgentsAutoPolicy object`

            The server decides each tool call individually: it judges, from the tool, its input, and the session content so far, whether the call is safe to execute or high-risk, and evaluates it to allow when judged safe and to deny when judged high-risk. A call the server cannot reach a judgement on evaluates to ask, or for some causes to deny, for example when the organization is out of credits or has reached a spend limit.

      - `default_config: BetaManagedAgentsAgentToolsetDefaultConfig`

        Resolved default configuration for agent tools.

  - `updated_at: string`

    When this version was written.

    format: date-time

  - `version: number`

    The agent's current version. Starts at 1 and increments when an update changes the agent.

    format: int32

  - `execution_identity: optional BetaManagedAgentsBedrockExecutionIdentity or null`

    The IAM role that a session of this agent can take when its create-session request names no role (see the text of `execution_identity` on create session), as an object: `{"type": "aws_role", "role_arn": "<role ARN>"}`. This field does not limit the roles of the agent's sessions: a create-session request can name another role. It is not the execution role of the session's sandbox. This field is null only for an agent that was stored with no role, which no request can create.

    - `BetaManagedAgentsAWSRoleExecutionIdentity object`

      An AWS IAM role principal as returned in API responses.

      - `type: "aws_role"`

      - `role_arn: string`

        The IAM role's ARN.

### Example

```bash
curl https://bedrock.$AWS_REGION.amazonaws.com/anthropic/v1/agents/$AGENT_ID/archive \
    -X POST \
    -H 'anthropic-version: 2026-10-21' \
    -H 'anthropic-beta: managed-agents-2026-04-01' \
    --aws-sigv4 "aws:amz:$AWS_REGION:bedrock" \
    --user "$AWS_ACCESS_KEY_ID:$AWS_SECRET_ACCESS_KEY" \
    -H "x-amz-security-token: $AWS_SESSION_TOKEN"
```

#### Response (200)

```json
{
  "id": "agent_011CZkYpogX7uDKUyvBTophP",
  "archived_at": null,
  "created_at": "2026-03-15T10:00:00Z",
  "created_by": {
    "arn": "arn:aws:iam::111122223333:role/ExampleRole",
    "role_id": "AROAEXAMPLEID",
    "type": "role_actor"
  },
  "description": "A general-purpose starter agent.",
  "mcp_servers": [
    {
      "gateway_arn": "arn:aws:bedrock-agentcore:us-east-1:111122223333:gateway/example-gateway-a1b2c3d4e5",
      "name": "example-mcp",
      "type": "aws_agentcore_gateway"
    }
  ],
  "metadata": {
    "foo": "bar"
  },
  "model": {
    "id": "us.anthropic.claude-sonnet-5-5",
    "effort": {
      "type": "low"
    },
    "inference_geo": "inference_geo",
    "speed": "standard"
  },
  "multiagent": null,
  "name": "My First Agent",
  "resource_arn": null,
  "skills": [
    {
      "path": "/workspace/skills",
      "type": "sandbox_path"
    }
  ],
  "system": "You are a general-purpose agent that can research, write code, run commands, and use connected tools to complete the user's task end to end.",
  "tools": [
    {
      "configs": [],
      "default_config": {
        "enabled": true,
        "permission_policy": {
          "type": "always_ask"
        }
      },
      "type": "agent_toolset_20260401"
    },
    {
      "configs": [],
      "default_config": {
        "enabled": true,
        "permission_policy": {
          "type": "always_ask"
        }
      },
      "mcp_server_name": "example-mcp",
      "type": "mcp_toolset"
    }
  ],
  "type": "agent",
  "updated_at": "2026-03-15T10:00:00Z",
  "version": 1,
  "execution_identity": {
    "role_arn": "arn:aws:iam::111122223333:role/ExampleAgentRole",
    "type": "aws_role"
  }
}
```

## Domain types

### Beta Managed Agents AWS Agent Core Gateway MCP Server

- `BetaManagedAgentsAWSAgentCoreGatewayMCPServer object`

  MCP server connection through an Amazon Bedrock AgentCore gateway as returned in API responses.

  - `type: "aws_agentcore_gateway"`

  - `gateway_arn: string`

    ARN of the gateway.

  - `name: string`

    Unique name of this server, referenced by mcp_toolset configurations.

### Beta Managed Agents AWS Agent Core Gateway MCP Server Params

- `BetaManagedAgentsAWSAgentCoreGatewayMCPServerParams object`

  MCP server connection through an Amazon Bedrock AgentCore gateway.

  - `type: "aws_agentcore_gateway"`

  - `gateway_arn: string`

    ARN of the gateway. Each server of an agent names a different gateway.

    minLength: 1, maxLength: 2048, pattern: ^arn:aws:bedrock-agentcore:[a-z]{2}(-[a-z]+)+-[0-9]:[0-9]{12}:gateway/([0-9a-z]-?){1,48}-[0-9a-z]{10}$

  - `name: string`

    Unique name for this server, referenced by mcp_toolset configurations. 1-255 characters.

    minLength: 1, maxLength: 255

### Beta Managed Agents Bedrock Agent

- `BetaManagedAgentsBedrockAgent object`

  A Managed Agents `agent` on Amazon Bedrock.

  - `type: "agent"`

  - `id: string`

    Unique identifier of the agent.

    pattern: ^agent_(local_)?01[1-9A-HJ-NP-Za-km-z]{22}$

  - `archived_at: string or null`

    When the agent was archived. Null if not archived.

    format: date-time

  - `created_at: string`

    When version 1 was created. The same on every version.

    format: date-time

  - `created_by: BetaManagedAgentsCallerIdentity or null`

    The caller that created the agent. The same on every version. Null when no creator was recorded.

    - `BetaManagedAgentsPersonActor object`

      A person who signed in through an identity provider.

      - `type: "person_actor"`

      - `issuer: string`

        The person's identity provider.

        maxLength: 512

      - `subject: string`

        The person's subject at that identity provider.

        maxLength: 1024

    - `BetaManagedAgentsRoleActor object`

      An IAM role.

      - `type: "role_actor"`

      - `arn: string`

        The IAM role's ARN.

        maxLength: 768

      - `role_id: string`

        The IAM role's unique ID.

        maxLength: 128

    - `BetaManagedAgentsIAMUserActor object`

      An IAM user.

      - `type: "iam_user_actor"`

      - `arn: string`

        The IAM user's ARN at the time of the request. Renaming the user changes its ARN and not its ID.

        maxLength: 768

      - `iam_user_id: string`

        The IAM user's unique ID.

        maxLength: 128

    - `BetaManagedAgentsRootUserActor object`

      The root user of an AWS account.

      - `type: "root_user_actor"`

      - `arn: string`

        The root user's ARN.

        maxLength: 768

  - `description: string or null`

    Description of what the agent does. Null until set.

  - `mcp_servers: array of BetaManagedAgentsGatewayMCPServer`

    MCP servers the agent connects to.

    - `BetaManagedAgentsAWSAgentCoreGatewayMCPServer object`

      MCP server connection through an Amazon Bedrock AgentCore gateway as returned in API responses.

      - `type: "aws_agentcore_gateway"`

      - `gateway_arn: string`

        ARN of the gateway.

      - `name: string`

        Unique name of this server, referenced by mcp_toolset configurations.

  - `metadata: map[string]`

    Arbitrary key-value metadata.

  - `model: BetaManagedAgentsModelConfig`

    Model the agent uses.

    - `id: BetaManagedAgentsModel`

      The model that will power your agent.

      See [models](https://docs.anthropic.com/en/docs/models-overview) for additional details and options.

      - `"claude-opus-5-6"`

        Powerful intelligence for coding, knowledge work, and long-running agents

      - `"claude-sonnet-5-6"`

        Efficient model for coding and agents

      - `"claude-fable-5-2"`

        Built for the most ambitious work in coding, enterprise workflows, and the sciences

      - `"claude-haiku-5-5"`

        Fastest model for high-volume, real-time tasks

      - `"claude-sonnet-5-5"`

        Efficient model for coding and agents

      - `"claude-opus-5-5"`

        Powerful intelligence for coding, knowledge work, and long-running agents

      - `"claude-fable-5-1"`

        Frontier intelligence for ambitious tasks across coding, scientific discovery, and enterprise workflows

      - `"claude-sonnet-5"`

        Efficient model for coding and agents

      - `"claude-fable-5"`

        Next generation of intelligence for the hardest knowledge work and coding problems

      - `"claude-opus-5"`

        Powerful intelligence for long-running agents and coding

      - `"claude-opus-4-8"`

        Powerful intelligence for long-running agents and coding

      - `"claude-opus-4-7"`

        Powerful intelligence for long-running agents and coding

      - `"claude-opus-4-6"`

        Powerful intelligence for long-running agents and coding

      - `"claude-sonnet-4-6"`

        Best combination of speed and intelligence

      - `"claude-haiku-4-5"`

      - `"claude-haiku-4-5-20251001"`

      - `"claude-opus-4-5"`

        **Deprecated**: Will reach end-of-life on January 22, 2027. Please migrate to claude-opus-5-5. Visit https://docs.anthropic.com/en/docs/resources/model-deprecations for more information.

        Powerful intelligence for long-running agents and coding

      - `"claude-opus-4-5-20251101"`

        **Deprecated**: Will reach end-of-life on January 22, 2027. Please migrate to claude-opus-5-5. Visit https://docs.anthropic.com/en/docs/resources/model-deprecations for more information.

        Powerful intelligence for long-running agents and coding

      - `string`

    - `effort: optional BetaManagedAgentsEffortLow or BetaManagedAgentsEffortMedium or BetaManagedAgentsEffortHigh or 2 more`

      How hard Claude works on each inference call. One of `low`, `medium`, `high`, `xhigh`, `max`. Always present; resolved to the per-model default at save time when not supplied.

      - `BetaManagedAgentsEffortLow object`

        Low effort. Favors latency over reasoning depth.

        - `type: "low"`

      - `BetaManagedAgentsEffortMedium object`

        Medium effort. Balances latency and reasoning depth.

        - `type: "medium"`

      - `BetaManagedAgentsEffortHigh object`

        High effort. Favors reasoning depth.

        - `type: "high"`

      - `BetaManagedAgentsEffortXHigh object`

        Extra-high effort. Not all models accept this level.

        - `type: "xhigh"`

      - `BetaManagedAgentsEffortMax object`

        Maximum effort. Favors reasoning depth over latency.

        - `type: "max"`

    - `inference_geo: optional string`

      Geographic region for model inference. When unset, requests fall through to the workspace's default_inference_geo.

    - `speed: optional "standard" or "fast"`

      Inference speed mode. `fast` provides significantly faster output token generation at premium pricing. Defaults to `standard`. Not all models support `fast`; invalid combinations are rejected at create time.

      - `"standard"`

      - `"fast"`

  - `multiagent: BetaManagedAgentsBedrockMultiagent or null`

    Multiagent orchestration configuration. Null when the agent is single-threaded.

    - `BetaManagedAgentsBedrockMultiagentCoordinator object`

      Resolved coordinator topology with a concrete agent roster.

      - `type: "coordinator"`

      - `agents: array of BetaManagedAgentsBedrockMultiagentRosterEntry`

        Agents the coordinator may spawn as session threads, each resolved to a specific version.

        - `BetaManagedAgentsAgentReference object`

          A resolved agent reference with a concrete version.

          - `type: "agent"`

          - `id: string`

          - `version: number`

            format: int32

  - `name: string`

    Human-readable name of the agent.

  - `resource_arn: string or null`

    ARN of the agent itself, not of an IAM role. It never changes. Null for an agent that was created without one.

    maxLength: 512

  - `skills: array of BetaManagedAgentsSandboxSkill`

    Folders of skills available to the agent.

    - `BetaManagedAgentsSandboxPathSkill object`

      A folder in the session's sandbox that contains skills, as returned in API responses.

      - `type: "sandbox_path"`

      - `path: string`

        Absolute path of the folder.

    - `BetaManagedAgentsS3MountSkill object`

      An S3 folder that contains skills, as returned in API responses.

      - `type: "s3_mount"`

      - `mount_path: string`

        Where the folder is mounted in the sandbox.

      - `region: string`

        AWS Region of the bucket.

      - `s3_uri: string`

        The S3 folder, with exactly one trailing `/`. `{session_id}` is returned as written.

  - `system: string or null`

    System prompt. Null until set.

  - `tools: array of BetaManagedAgentsBedrockAgentTool`

    Tool configurations available to the agent, with every default filled in.

    - `BetaManagedAgentsAgentToolset20260401 object`

      - `type: "agent_toolset_20260401"`

      - `configs: array of BetaManagedAgentsAgentToolConfig`

        - `BetaManagedAgentsBashToolConfig object`

          Configuration for the bash tool.

          - `type: "bash"`

          - `enabled: boolean`

          - `name: "bash"`

          - `permission_policy: BetaManagedAgentsAlwaysAllowPolicy or BetaManagedAgentsAlwaysAskPolicy or BetaManagedAgentsAutoPolicy`

            Permission policy for tool execution.

            - `BetaManagedAgentsAlwaysAllowPolicy object`

              Tool calls are automatically approved without user confirmation.

              - `type: "always_allow"`

            - `BetaManagedAgentsAlwaysAskPolicy object`

              Tool calls require user confirmation before execution.

              - `type: "always_ask"`

            - `BetaManagedAgentsAutoPolicy object`

              The server decides each tool call individually: it judges, from the tool, its input, and the session content so far, whether the call is safe to execute or high-risk, and evaluates it to allow when judged safe and to deny when judged high-risk. A call the server cannot reach a judgement on evaluates to ask, or for some causes to deny, for example when the organization is out of credits or has reached a spend limit.

              - `type: "auto"`

        - `BetaManagedAgentsEditToolConfig object`

          Configuration for the edit tool.

          - `type: "edit"`

          - `enabled: boolean`

          - `name: "edit"`

          - `permission_policy: BetaManagedAgentsAlwaysAllowPolicy or BetaManagedAgentsAlwaysAskPolicy or BetaManagedAgentsAutoPolicy`

            Permission policy for tool execution.

            - `BetaManagedAgentsAlwaysAllowPolicy object`

              Tool calls are automatically approved without user confirmation.

            - `BetaManagedAgentsAlwaysAskPolicy object`

              Tool calls require user confirmation before execution.

            - `BetaManagedAgentsAutoPolicy object`

              The server decides each tool call individually: it judges, from the tool, its input, and the session content so far, whether the call is safe to execute or high-risk, and evaluates it to allow when judged safe and to deny when judged high-risk. A call the server cannot reach a judgement on evaluates to ask, or for some causes to deny, for example when the organization is out of credits or has reached a spend limit.

        - `BetaManagedAgentsReadToolConfig object`

          Configuration for the read tool.

          - `type: "read"`

          - `enabled: boolean`

          - `name: "read"`

          - `permission_policy: BetaManagedAgentsAlwaysAllowPolicy or BetaManagedAgentsAlwaysAskPolicy or BetaManagedAgentsAutoPolicy`

            Permission policy for tool execution.

            - `BetaManagedAgentsAlwaysAllowPolicy object`

              Tool calls are automatically approved without user confirmation.

            - `BetaManagedAgentsAlwaysAskPolicy object`

              Tool calls require user confirmation before execution.

            - `BetaManagedAgentsAutoPolicy object`

              The server decides each tool call individually: it judges, from the tool, its input, and the session content so far, whether the call is safe to execute or high-risk, and evaluates it to allow when judged safe and to deny when judged high-risk. A call the server cannot reach a judgement on evaluates to ask, or for some causes to deny, for example when the organization is out of credits or has reached a spend limit.

        - `BetaManagedAgentsWriteToolConfig object`

          Configuration for the write tool.

          - `type: "write"`

          - `enabled: boolean`

          - `name: "write"`

          - `permission_policy: BetaManagedAgentsAlwaysAllowPolicy or BetaManagedAgentsAlwaysAskPolicy or BetaManagedAgentsAutoPolicy`

            Permission policy for tool execution.

            - `BetaManagedAgentsAlwaysAllowPolicy object`

              Tool calls are automatically approved without user confirmation.

            - `BetaManagedAgentsAlwaysAskPolicy object`

              Tool calls require user confirmation before execution.

            - `BetaManagedAgentsAutoPolicy object`

              The server decides each tool call individually: it judges, from the tool, its input, and the session content so far, whether the call is safe to execute or high-risk, and evaluates it to allow when judged safe and to deny when judged high-risk. A call the server cannot reach a judgement on evaluates to ask, or for some causes to deny, for example when the organization is out of credits or has reached a spend limit.

        - `BetaManagedAgentsGlobToolConfig object`

          Configuration for the glob tool.

          - `type: "glob"`

          - `enabled: boolean`

          - `name: "glob"`

          - `permission_policy: BetaManagedAgentsAlwaysAllowPolicy or BetaManagedAgentsAlwaysAskPolicy or BetaManagedAgentsAutoPolicy`

            Permission policy for tool execution.

            - `BetaManagedAgentsAlwaysAllowPolicy object`

              Tool calls are automatically approved without user confirmation.

            - `BetaManagedAgentsAlwaysAskPolicy object`

              Tool calls require user confirmation before execution.

            - `BetaManagedAgentsAutoPolicy object`

              The server decides each tool call individually: it judges, from the tool, its input, and the session content so far, whether the call is safe to execute or high-risk, and evaluates it to allow when judged safe and to deny when judged high-risk. A call the server cannot reach a judgement on evaluates to ask, or for some causes to deny, for example when the organization is out of credits or has reached a spend limit.

        - `BetaManagedAgentsGrepToolConfig object`

          Configuration for the grep tool.

          - `type: "grep"`

          - `enabled: boolean`

          - `name: "grep"`

          - `permission_policy: BetaManagedAgentsAlwaysAllowPolicy or BetaManagedAgentsAlwaysAskPolicy or BetaManagedAgentsAutoPolicy`

            Permission policy for tool execution.

            - `BetaManagedAgentsAlwaysAllowPolicy object`

              Tool calls are automatically approved without user confirmation.

            - `BetaManagedAgentsAlwaysAskPolicy object`

              Tool calls require user confirmation before execution.

            - `BetaManagedAgentsAutoPolicy object`

              The server decides each tool call individually: it judges, from the tool, its input, and the session content so far, whether the call is safe to execute or high-risk, and evaluates it to allow when judged safe and to deny when judged high-risk. A call the server cannot reach a judgement on evaluates to ask, or for some causes to deny, for example when the organization is out of credits or has reached a spend limit.

        - `BetaManagedAgentsWebFetchToolConfig object`

          Configuration for the web_fetch tool.

          - `type: "web_fetch"`

          - `enabled: boolean`

          - `name: "web_fetch"`

          - `permission_policy: BetaManagedAgentsAlwaysAllowPolicy or BetaManagedAgentsAlwaysAskPolicy or BetaManagedAgentsAutoPolicy`

            Permission policy for tool execution.

            - `BetaManagedAgentsAlwaysAllowPolicy object`

              Tool calls are automatically approved without user confirmation.

            - `BetaManagedAgentsAlwaysAskPolicy object`

              Tool calls require user confirmation before execution.

            - `BetaManagedAgentsAutoPolicy object`

              The server decides each tool call individually: it judges, from the tool, its input, and the session content so far, whether the call is safe to execute or high-risk, and evaluates it to allow when judged safe and to deny when judged high-risk. A call the server cannot reach a judgement on evaluates to ask, or for some causes to deny, for example when the organization is out of credits or has reached a spend limit.

          - `url_sources: BetaManagedAgentsWebFetchURLSources or null`

            Which sources contribute URLs the tool may fetch, always in the object form. Null when not set, which allows every source.

            - `client_tool_results: BetaManagedAgentsWebFetchURLSourceToolFilter or null`

              Which custom tools' results contribute URLs that may be fetched. Null when not set, which allows every custom tool's results.

              - `BetaManagedAgentsWebFetchURLSourceAll object`

                Every URL from this source may be fetched. This is the default.

                - `type: "all"`

              - `BetaManagedAgentsWebFetchURLSourceNone object`

                This source contributes no URLs that may be fetched.

                - `type: "none"`

              - `BetaManagedAgentsWebFetchURLSourceOnly object`

                Only the named tools' results contribute URLs that may be fetched.

                - `type: "only"`

                - `tools: array of BetaManagedAgentsWebFetchURLSourceToolReference`

                  The tools whose results contribute. Between 1 and 128 entries, each with a different name. An empty list is rejected; use "none" to allow no tool's results.

                  - `type: "tool_reference"`

                    Must be "tool_reference".

                  - `name: string`

                    Name of the tool. Compared exactly, so upper and lower case letters are different.

                    minLength: 1, maxLength: 128

              - `BetaManagedAgentsWebFetchURLSourceExcept object`

                Every tool's results contribute URLs that may be fetched, except the named tools' results.

                - `type: "except"`

                - `tools: array of BetaManagedAgentsWebFetchURLSourceToolReference`

                  The tools whose results do not contribute. Between 1 and 128 entries, each with a different name. An empty list is rejected; use "all" to leave out no tool's results.

                  - `type: "tool_reference"`

                    Must be "tool_reference".

                  - `name: string`

                    Name of the tool. Compared exactly, so upper and lower case letters are different.

                    minLength: 1, maxLength: 128

            - `server_tool_results: BetaManagedAgentsWebFetchURLSourceToolFilter or null`

              Which of the web_search and web_fetch tools' results contribute URLs that may be fetched. Null when not set, which allows both.

            - `user_input: BetaManagedAgentsWebFetchURLSourceUserInput or null`

              Whether URLs in the text of user messages may be fetched. Null when not set, which allows them.

              - `BetaManagedAgentsWebFetchURLSourceAll object`

                Every URL from this source may be fetched. This is the default.

              - `BetaManagedAgentsWebFetchURLSourceNone object`

                This source contributes no URLs that may be fetched.

          - `allowed_domains: optional array of string`

          - `blocked_domains: optional array of string`

          - `max_content_tokens: optional number or null`

            format: int32

        - `BetaManagedAgentsWebSearchToolConfig object`

          Configuration for the web_search tool.

          - `type: "web_search"`

          - `enabled: boolean`

          - `name: "web_search"`

          - `permission_policy: BetaManagedAgentsAlwaysAllowPolicy or BetaManagedAgentsAlwaysAskPolicy or BetaManagedAgentsAutoPolicy`

            Permission policy for tool execution.

            - `BetaManagedAgentsAlwaysAllowPolicy object`

              Tool calls are automatically approved without user confirmation.

            - `BetaManagedAgentsAlwaysAskPolicy object`

              Tool calls require user confirmation before execution.

            - `BetaManagedAgentsAutoPolicy object`

              The server decides each tool call individually: it judges, from the tool, its input, and the session content so far, whether the call is safe to execute or high-risk, and evaluates it to allow when judged safe and to deny when judged high-risk. A call the server cannot reach a judgement on evaluates to ask, or for some causes to deny, for example when the organization is out of credits or has reached a spend limit.

          - `allowed_domains: optional array of string`

          - `blocked_domains: optional array of string`

          - `user_location: optional BetaManagedAgentsUserLocation or null`

            Approximate user location for search result localization.

            - `type: "approximate"`

              Location precision. Only "approximate" is supported.

            - `city: optional string or null`

              City name.

              minLength: 1, maxLength: 255

            - `country: optional string or null`

              Two-letter ISO 3166-1 country code, uppercase.

              pattern: ^[A-Z]{2}$

            - `region: optional string or null`

              Region or state name.

              minLength: 1, maxLength: 255

            - `timezone: optional string or null`

              IANA timezone identifier, e.g. "America/Los_Angeles".

              minLength: 1, maxLength: 255

      - `default_config: BetaManagedAgentsAgentToolsetDefaultConfig`

        Resolved default configuration for agent tools.

        - `enabled: boolean`

        - `permission_policy: BetaManagedAgentsAlwaysAllowPolicy or BetaManagedAgentsAlwaysAskPolicy or BetaManagedAgentsAutoPolicy`

          Permission policy for tool execution.

          - `BetaManagedAgentsAlwaysAllowPolicy object`

            Tool calls are automatically approved without user confirmation.

          - `BetaManagedAgentsAlwaysAskPolicy object`

            Tool calls require user confirmation before execution.

          - `BetaManagedAgentsAutoPolicy object`

            The server decides each tool call individually: it judges, from the tool, its input, and the session content so far, whether the call is safe to execute or high-risk, and evaluates it to allow when judged safe and to deny when judged high-risk. A call the server cannot reach a judgement on evaluates to ask, or for some causes to deny, for example when the organization is out of credits or has reached a spend limit.

    - `BetaManagedAgentsMCPToolset object`

      - `type: "mcp_toolset"`

      - `configs: array of BetaManagedAgentsMCPToolConfig`

        - `enabled: boolean`

        - `name: string`

        - `permission_policy: BetaManagedAgentsAlwaysAllowPolicy or BetaManagedAgentsAlwaysAskPolicy or BetaManagedAgentsAutoPolicy`

          Permission policy for tool execution.

          - `BetaManagedAgentsAlwaysAllowPolicy object`

            Tool calls are automatically approved without user confirmation.

          - `BetaManagedAgentsAlwaysAskPolicy object`

            Tool calls require user confirmation before execution.

          - `BetaManagedAgentsAutoPolicy object`

            The server decides each tool call individually: it judges, from the tool, its input, and the session content so far, whether the call is safe to execute or high-risk, and evaluates it to allow when judged safe and to deny when judged high-risk. A call the server cannot reach a judgement on evaluates to ask, or for some causes to deny, for example when the organization is out of credits or has reached a spend limit.

      - `default_config: BetaManagedAgentsMCPToolsetDefaultConfig`

        Resolved default configuration for all tools from an MCP server.

        - `enabled: boolean`

        - `permission_policy: BetaManagedAgentsAlwaysAllowPolicy or BetaManagedAgentsAlwaysAskPolicy or BetaManagedAgentsAutoPolicy`

          Permission policy for tool execution.

          - `BetaManagedAgentsAlwaysAllowPolicy object`

            Tool calls are automatically approved without user confirmation.

          - `BetaManagedAgentsAlwaysAskPolicy object`

            Tool calls require user confirmation before execution.

          - `BetaManagedAgentsAutoPolicy object`

            The server decides each tool call individually: it judges, from the tool, its input, and the session content so far, whether the call is safe to execute or high-risk, and evaluates it to allow when judged safe and to deny when judged high-risk. A call the server cannot reach a judgement on evaluates to ask, or for some causes to deny, for example when the organization is out of credits or has reached a spend limit.

      - `mcp_server_name: string`

    - `BetaManagedAgentsCustomTool object`

      A custom tool as returned in API responses.

      - `type: "custom"`

      - `description: string`

      - `input_schema: BetaManagedAgentsCustomToolInputSchema`

        JSON Schema for custom tool input parameters.

        - `type: "object"`

        - `properties: optional map[unknown] or null`

        - `required: optional array of string or null`

      - `name: string`

      - `permission_policy: optional BetaManagedAgentsAlwaysAllowPolicy or BetaManagedAgentsAlwaysAskPolicy or BetaManagedAgentsAutoPolicy`

        Permission policy for this tool. Can be absent when none was set, which means always_allow.

        - `BetaManagedAgentsAlwaysAllowPolicy object`

          Tool calls are automatically approved without user confirmation.

        - `BetaManagedAgentsAlwaysAskPolicy object`

          Tool calls require user confirmation before execution.

        - `BetaManagedAgentsAutoPolicy object`

          The server decides each tool call individually: it judges, from the tool, its input, and the session content so far, whether the call is safe to execute or high-risk, and evaluates it to allow when judged safe and to deny when judged high-risk. A call the server cannot reach a judgement on evaluates to ask, or for some causes to deny, for example when the organization is out of credits or has reached a spend limit.

    - `BetaManagedAgentsMemoryToolset20261030 object`

      The memory toolset of an agent, with every default filled in.

      - `type: "memory_toolset_20261030"`

      - `configs: array of BetaManagedAgentsMemoryToolConfig`

        The entries the request sent, in its order. Empty if it sent none.

        - `type: BetaManagedAgentsMemoryToolName`

          The same value as `name`.

          - `"memory_list"`

          - `"memory_read"`

          - `"memory_search"`

          - `"memory_write"`

          - `"memory_str_replace"`

          - `"memory_append"`

          - `"memory_delete"`

        - `enabled: boolean`

        - `name: BetaManagedAgentsMemoryToolName`

          Memory tool identifier. `memory_list`, `memory_read` and `memory_search` read. `memory_write`, `memory_str_replace`, `memory_append` and `memory_delete` write.

        - `permission_policy: BetaManagedAgentsAlwaysAllowPolicy or BetaManagedAgentsAlwaysAskPolicy or BetaManagedAgentsAutoPolicy`

          Permission policy for tool execution.

          - `BetaManagedAgentsAlwaysAllowPolicy object`

            Tool calls are automatically approved without user confirmation.

          - `BetaManagedAgentsAlwaysAskPolicy object`

            Tool calls require user confirmation before execution.

          - `BetaManagedAgentsAutoPolicy object`

            The server decides each tool call individually: it judges, from the tool, its input, and the session content so far, whether the call is safe to execute or high-risk, and evaluates it to allow when judged safe and to deny when judged high-risk. A call the server cannot reach a judgement on evaluates to ask, or for some causes to deny, for example when the organization is out of credits or has reached a spend limit.

      - `default_config: BetaManagedAgentsAgentToolsetDefaultConfig`

        Resolved default configuration for agent tools.

  - `updated_at: string`

    When this version was written.

    format: date-time

  - `version: number`

    The agent's current version. Starts at 1 and increments when an update changes the agent.

    format: int32

  - `execution_identity: optional BetaManagedAgentsBedrockExecutionIdentity or null`

    The IAM role that a session of this agent can take when its create-session request names no role (see the text of `execution_identity` on create session), as an object: `{"type": "aws_role", "role_arn": "<role ARN>"}`. This field does not limit the roles of the agent's sessions: a create-session request can name another role. It is not the execution role of the session's sandbox. This field is null only for an agent that was stored with no role, which no request can create.

    - `BetaManagedAgentsAWSRoleExecutionIdentity object`

      An AWS IAM role principal as returned in API responses.

      - `type: "aws_role"`

      - `role_arn: string`

        The IAM role's ARN.

### Beta Managed Agents Bedrock Agent List Item

- `BetaManagedAgentsBedrockAgentListItem object`

  A Managed Agents `agent` on Amazon Bedrock, as a list returns it, with only these fields. To read the other fields, such as `system`, `tools` and `metadata`, retrieve the agent by its `id`, with `version` for a version that is not the current one.

  - `type: "agent"`

  - `id: string`

    Unique identifier of the agent.

    pattern: ^agent_(local_)?01[1-9A-HJ-NP-Za-km-z]{22}$

  - `archived_at: string or null`

    When the agent was archived. Null if not archived.

    format: date-time

  - `created_at: string`

    When version 1 was created. The same on every version.

    format: date-time

  - `model: BetaManagedAgentsBedrockAgentListItemModel`

    Model the agent uses. A list returns only the model's `id`.

    - `id: BetaManagedAgentsModel`

      The model that will power your agent.

      See [models](https://docs.anthropic.com/en/docs/models-overview) for additional details and options.

      - `"claude-opus-5-6"`

        Powerful intelligence for coding, knowledge work, and long-running agents

      - `"claude-sonnet-5-6"`

        Efficient model for coding and agents

      - `"claude-fable-5-2"`

        Built for the most ambitious work in coding, enterprise workflows, and the sciences

      - `"claude-haiku-5-5"`

        Fastest model for high-volume, real-time tasks

      - `"claude-sonnet-5-5"`

        Efficient model for coding and agents

      - `"claude-opus-5-5"`

        Powerful intelligence for coding, knowledge work, and long-running agents

      - `"claude-fable-5-1"`

        Frontier intelligence for ambitious tasks across coding, scientific discovery, and enterprise workflows

      - `"claude-sonnet-5"`

        Efficient model for coding and agents

      - `"claude-fable-5"`

        Next generation of intelligence for the hardest knowledge work and coding problems

      - `"claude-opus-5"`

        Powerful intelligence for long-running agents and coding

      - `"claude-opus-4-8"`

        Powerful intelligence for long-running agents and coding

      - `"claude-opus-4-7"`

        Powerful intelligence for long-running agents and coding

      - `"claude-opus-4-6"`

        Powerful intelligence for long-running agents and coding

      - `"claude-sonnet-4-6"`

        Best combination of speed and intelligence

      - `"claude-haiku-4-5"`

      - `"claude-haiku-4-5-20251001"`

      - `"claude-opus-4-5"`

        **Deprecated**: Will reach end-of-life on January 22, 2027. Please migrate to claude-opus-5-5. Visit https://docs.anthropic.com/en/docs/resources/model-deprecations for more information.

        Powerful intelligence for long-running agents and coding

      - `"claude-opus-4-5-20251101"`

        **Deprecated**: Will reach end-of-life on January 22, 2027. Please migrate to claude-opus-5-5. Visit https://docs.anthropic.com/en/docs/resources/model-deprecations for more information.

        Powerful intelligence for long-running agents and coding

      - `string`

  - `name: string`

    Human-readable name of the agent.

  - `resource_arn: string or null`

    ARN of the agent itself, not of an IAM role. It never changes. Null for an agent that was created without one.

    maxLength: 512

  - `updated_at: string`

    When this version was written.

    format: date-time

  - `version: number`

    The version of the agent that this item shows. In the list of agents, it is the agent's current version. In the list of an agent's versions, each item shows a different version. Starts at 1 and increments when an update changes the agent.

    format: int32

### Beta Managed Agents Bedrock Agent List Item Model

- `BetaManagedAgentsBedrockAgentListItemModel object`

  The model of an `agent` in a list on Amazon Bedrock: its ID only. Retrieve the agent to read the model's other settings.

  - `id: BetaManagedAgentsModel`

    The model that will power your agent.

    See [models](https://docs.anthropic.com/en/docs/models-overview) for additional details and options.

    - `"claude-opus-5-6"`

      Powerful intelligence for coding, knowledge work, and long-running agents

    - `"claude-sonnet-5-6"`

      Efficient model for coding and agents

    - `"claude-fable-5-2"`

      Built for the most ambitious work in coding, enterprise workflows, and the sciences

    - `"claude-haiku-5-5"`

      Fastest model for high-volume, real-time tasks

    - `"claude-sonnet-5-5"`

      Efficient model for coding and agents

    - `"claude-opus-5-5"`

      Powerful intelligence for coding, knowledge work, and long-running agents

    - `"claude-fable-5-1"`

      Frontier intelligence for ambitious tasks across coding, scientific discovery, and enterprise workflows

    - `"claude-sonnet-5"`

      Efficient model for coding and agents

    - `"claude-fable-5"`

      Next generation of intelligence for the hardest knowledge work and coding problems

    - `"claude-opus-5"`

      Powerful intelligence for long-running agents and coding

    - `"claude-opus-4-8"`

      Powerful intelligence for long-running agents and coding

    - `"claude-opus-4-7"`

      Powerful intelligence for long-running agents and coding

    - `"claude-opus-4-6"`

      Powerful intelligence for long-running agents and coding

    - `"claude-sonnet-4-6"`

      Best combination of speed and intelligence

    - `"claude-haiku-4-5"`

    - `"claude-haiku-4-5-20251001"`

    - `"claude-opus-4-5"`

      **Deprecated**: Will reach end-of-life on January 22, 2027. Please migrate to claude-opus-5-5. Visit https://docs.anthropic.com/en/docs/resources/model-deprecations for more information.

      Powerful intelligence for long-running agents and coding

    - `"claude-opus-4-5-20251101"`

      **Deprecated**: Will reach end-of-life on January 22, 2027. Please migrate to claude-opus-5-5. Visit https://docs.anthropic.com/en/docs/resources/model-deprecations for more information.

      Powerful intelligence for long-running agents and coding

    - `string`

### Beta Managed Agents Bedrock Agent Tool

- `BetaManagedAgentsBedrockAgentTool = BetaManagedAgentsAgentToolset20260401 or BetaManagedAgentsMCPToolset or BetaManagedAgentsCustomTool or BetaManagedAgentsMemoryToolset20261030`

  Union type for tool configurations returned in API responses on Amazon Bedrock.

  - `BetaManagedAgentsAgentToolset20260401 object`

    - `type: "agent_toolset_20260401"`

    - `configs: array of BetaManagedAgentsAgentToolConfig`

      - `BetaManagedAgentsBashToolConfig object`

        Configuration for the bash tool.

        - `type: "bash"`

        - `enabled: boolean`

        - `name: "bash"`

        - `permission_policy: BetaManagedAgentsAlwaysAllowPolicy or BetaManagedAgentsAlwaysAskPolicy or BetaManagedAgentsAutoPolicy`

          Permission policy for tool execution.

          - `BetaManagedAgentsAlwaysAllowPolicy object`

            Tool calls are automatically approved without user confirmation.

            - `type: "always_allow"`

          - `BetaManagedAgentsAlwaysAskPolicy object`

            Tool calls require user confirmation before execution.

            - `type: "always_ask"`

          - `BetaManagedAgentsAutoPolicy object`

            The server decides each tool call individually: it judges, from the tool, its input, and the session content so far, whether the call is safe to execute or high-risk, and evaluates it to allow when judged safe and to deny when judged high-risk. A call the server cannot reach a judgement on evaluates to ask, or for some causes to deny, for example when the organization is out of credits or has reached a spend limit.

            - `type: "auto"`

      - `BetaManagedAgentsEditToolConfig object`

        Configuration for the edit tool.

        - `type: "edit"`

        - `enabled: boolean`

        - `name: "edit"`

        - `permission_policy: BetaManagedAgentsAlwaysAllowPolicy or BetaManagedAgentsAlwaysAskPolicy or BetaManagedAgentsAutoPolicy`

          Permission policy for tool execution.

          - `BetaManagedAgentsAlwaysAllowPolicy object`

            Tool calls are automatically approved without user confirmation.

          - `BetaManagedAgentsAlwaysAskPolicy object`

            Tool calls require user confirmation before execution.

          - `BetaManagedAgentsAutoPolicy object`

            The server decides each tool call individually: it judges, from the tool, its input, and the session content so far, whether the call is safe to execute or high-risk, and evaluates it to allow when judged safe and to deny when judged high-risk. A call the server cannot reach a judgement on evaluates to ask, or for some causes to deny, for example when the organization is out of credits or has reached a spend limit.

      - `BetaManagedAgentsReadToolConfig object`

        Configuration for the read tool.

        - `type: "read"`

        - `enabled: boolean`

        - `name: "read"`

        - `permission_policy: BetaManagedAgentsAlwaysAllowPolicy or BetaManagedAgentsAlwaysAskPolicy or BetaManagedAgentsAutoPolicy`

          Permission policy for tool execution.

          - `BetaManagedAgentsAlwaysAllowPolicy object`

            Tool calls are automatically approved without user confirmation.

          - `BetaManagedAgentsAlwaysAskPolicy object`

            Tool calls require user confirmation before execution.

          - `BetaManagedAgentsAutoPolicy object`

            The server decides each tool call individually: it judges, from the tool, its input, and the session content so far, whether the call is safe to execute or high-risk, and evaluates it to allow when judged safe and to deny when judged high-risk. A call the server cannot reach a judgement on evaluates to ask, or for some causes to deny, for example when the organization is out of credits or has reached a spend limit.

      - `BetaManagedAgentsWriteToolConfig object`

        Configuration for the write tool.

        - `type: "write"`

        - `enabled: boolean`

        - `name: "write"`

        - `permission_policy: BetaManagedAgentsAlwaysAllowPolicy or BetaManagedAgentsAlwaysAskPolicy or BetaManagedAgentsAutoPolicy`

          Permission policy for tool execution.

          - `BetaManagedAgentsAlwaysAllowPolicy object`

            Tool calls are automatically approved without user confirmation.

          - `BetaManagedAgentsAlwaysAskPolicy object`

            Tool calls require user confirmation before execution.

          - `BetaManagedAgentsAutoPolicy object`

            The server decides each tool call individually: it judges, from the tool, its input, and the session content so far, whether the call is safe to execute or high-risk, and evaluates it to allow when judged safe and to deny when judged high-risk. A call the server cannot reach a judgement on evaluates to ask, or for some causes to deny, for example when the organization is out of credits or has reached a spend limit.

      - `BetaManagedAgentsGlobToolConfig object`

        Configuration for the glob tool.

        - `type: "glob"`

        - `enabled: boolean`

        - `name: "glob"`

        - `permission_policy: BetaManagedAgentsAlwaysAllowPolicy or BetaManagedAgentsAlwaysAskPolicy or BetaManagedAgentsAutoPolicy`

          Permission policy for tool execution.

          - `BetaManagedAgentsAlwaysAllowPolicy object`

            Tool calls are automatically approved without user confirmation.

          - `BetaManagedAgentsAlwaysAskPolicy object`

            Tool calls require user confirmation before execution.

          - `BetaManagedAgentsAutoPolicy object`

            The server decides each tool call individually: it judges, from the tool, its input, and the session content so far, whether the call is safe to execute or high-risk, and evaluates it to allow when judged safe and to deny when judged high-risk. A call the server cannot reach a judgement on evaluates to ask, or for some causes to deny, for example when the organization is out of credits or has reached a spend limit.

      - `BetaManagedAgentsGrepToolConfig object`

        Configuration for the grep tool.

        - `type: "grep"`

        - `enabled: boolean`

        - `name: "grep"`

        - `permission_policy: BetaManagedAgentsAlwaysAllowPolicy or BetaManagedAgentsAlwaysAskPolicy or BetaManagedAgentsAutoPolicy`

          Permission policy for tool execution.

          - `BetaManagedAgentsAlwaysAllowPolicy object`

            Tool calls are automatically approved without user confirmation.

          - `BetaManagedAgentsAlwaysAskPolicy object`

            Tool calls require user confirmation before execution.

          - `BetaManagedAgentsAutoPolicy object`

            The server decides each tool call individually: it judges, from the tool, its input, and the session content so far, whether the call is safe to execute or high-risk, and evaluates it to allow when judged safe and to deny when judged high-risk. A call the server cannot reach a judgement on evaluates to ask, or for some causes to deny, for example when the organization is out of credits or has reached a spend limit.

      - `BetaManagedAgentsWebFetchToolConfig object`

        Configuration for the web_fetch tool.

        - `type: "web_fetch"`

        - `enabled: boolean`

        - `name: "web_fetch"`

        - `permission_policy: BetaManagedAgentsAlwaysAllowPolicy or BetaManagedAgentsAlwaysAskPolicy or BetaManagedAgentsAutoPolicy`

          Permission policy for tool execution.

          - `BetaManagedAgentsAlwaysAllowPolicy object`

            Tool calls are automatically approved without user confirmation.

          - `BetaManagedAgentsAlwaysAskPolicy object`

            Tool calls require user confirmation before execution.

          - `BetaManagedAgentsAutoPolicy object`

            The server decides each tool call individually: it judges, from the tool, its input, and the session content so far, whether the call is safe to execute or high-risk, and evaluates it to allow when judged safe and to deny when judged high-risk. A call the server cannot reach a judgement on evaluates to ask, or for some causes to deny, for example when the organization is out of credits or has reached a spend limit.

        - `url_sources: BetaManagedAgentsWebFetchURLSources or null`

          Which sources contribute URLs the tool may fetch, always in the object form. Null when not set, which allows every source.

          - `client_tool_results: BetaManagedAgentsWebFetchURLSourceToolFilter or null`

            Which custom tools' results contribute URLs that may be fetched. Null when not set, which allows every custom tool's results.

            - `BetaManagedAgentsWebFetchURLSourceAll object`

              Every URL from this source may be fetched. This is the default.

              - `type: "all"`

            - `BetaManagedAgentsWebFetchURLSourceNone object`

              This source contributes no URLs that may be fetched.

              - `type: "none"`

            - `BetaManagedAgentsWebFetchURLSourceOnly object`

              Only the named tools' results contribute URLs that may be fetched.

              - `type: "only"`

              - `tools: array of BetaManagedAgentsWebFetchURLSourceToolReference`

                The tools whose results contribute. Between 1 and 128 entries, each with a different name. An empty list is rejected; use "none" to allow no tool's results.

                - `type: "tool_reference"`

                  Must be "tool_reference".

                - `name: string`

                  Name of the tool. Compared exactly, so upper and lower case letters are different.

                  minLength: 1, maxLength: 128

            - `BetaManagedAgentsWebFetchURLSourceExcept object`

              Every tool's results contribute URLs that may be fetched, except the named tools' results.

              - `type: "except"`

              - `tools: array of BetaManagedAgentsWebFetchURLSourceToolReference`

                The tools whose results do not contribute. Between 1 and 128 entries, each with a different name. An empty list is rejected; use "all" to leave out no tool's results.

                - `type: "tool_reference"`

                  Must be "tool_reference".

                - `name: string`

                  Name of the tool. Compared exactly, so upper and lower case letters are different.

                  minLength: 1, maxLength: 128

          - `server_tool_results: BetaManagedAgentsWebFetchURLSourceToolFilter or null`

            Which of the web_search and web_fetch tools' results contribute URLs that may be fetched. Null when not set, which allows both.

          - `user_input: BetaManagedAgentsWebFetchURLSourceUserInput or null`

            Whether URLs in the text of user messages may be fetched. Null when not set, which allows them.

            - `BetaManagedAgentsWebFetchURLSourceAll object`

              Every URL from this source may be fetched. This is the default.

            - `BetaManagedAgentsWebFetchURLSourceNone object`

              This source contributes no URLs that may be fetched.

        - `allowed_domains: optional array of string`

        - `blocked_domains: optional array of string`

        - `max_content_tokens: optional number or null`

          format: int32

      - `BetaManagedAgentsWebSearchToolConfig object`

        Configuration for the web_search tool.

        - `type: "web_search"`

        - `enabled: boolean`

        - `name: "web_search"`

        - `permission_policy: BetaManagedAgentsAlwaysAllowPolicy or BetaManagedAgentsAlwaysAskPolicy or BetaManagedAgentsAutoPolicy`

          Permission policy for tool execution.

          - `BetaManagedAgentsAlwaysAllowPolicy object`

            Tool calls are automatically approved without user confirmation.

          - `BetaManagedAgentsAlwaysAskPolicy object`

            Tool calls require user confirmation before execution.

          - `BetaManagedAgentsAutoPolicy object`

            The server decides each tool call individually: it judges, from the tool, its input, and the session content so far, whether the call is safe to execute or high-risk, and evaluates it to allow when judged safe and to deny when judged high-risk. A call the server cannot reach a judgement on evaluates to ask, or for some causes to deny, for example when the organization is out of credits or has reached a spend limit.

        - `allowed_domains: optional array of string`

        - `blocked_domains: optional array of string`

        - `user_location: optional BetaManagedAgentsUserLocation or null`

          Approximate user location for search result localization.

          - `type: "approximate"`

            Location precision. Only "approximate" is supported.

          - `city: optional string or null`

            City name.

            minLength: 1, maxLength: 255

          - `country: optional string or null`

            Two-letter ISO 3166-1 country code, uppercase.

            pattern: ^[A-Z]{2}$

          - `region: optional string or null`

            Region or state name.

            minLength: 1, maxLength: 255

          - `timezone: optional string or null`

            IANA timezone identifier, e.g. "America/Los_Angeles".

            minLength: 1, maxLength: 255

    - `default_config: BetaManagedAgentsAgentToolsetDefaultConfig`

      Resolved default configuration for agent tools.

      - `enabled: boolean`

      - `permission_policy: BetaManagedAgentsAlwaysAllowPolicy or BetaManagedAgentsAlwaysAskPolicy or BetaManagedAgentsAutoPolicy`

        Permission policy for tool execution.

        - `BetaManagedAgentsAlwaysAllowPolicy object`

          Tool calls are automatically approved without user confirmation.

        - `BetaManagedAgentsAlwaysAskPolicy object`

          Tool calls require user confirmation before execution.

        - `BetaManagedAgentsAutoPolicy object`

          The server decides each tool call individually: it judges, from the tool, its input, and the session content so far, whether the call is safe to execute or high-risk, and evaluates it to allow when judged safe and to deny when judged high-risk. A call the server cannot reach a judgement on evaluates to ask, or for some causes to deny, for example when the organization is out of credits or has reached a spend limit.

  - `BetaManagedAgentsMCPToolset object`

    - `type: "mcp_toolset"`

    - `configs: array of BetaManagedAgentsMCPToolConfig`

      - `enabled: boolean`

      - `name: string`

      - `permission_policy: BetaManagedAgentsAlwaysAllowPolicy or BetaManagedAgentsAlwaysAskPolicy or BetaManagedAgentsAutoPolicy`

        Permission policy for tool execution.

        - `BetaManagedAgentsAlwaysAllowPolicy object`

          Tool calls are automatically approved without user confirmation.

        - `BetaManagedAgentsAlwaysAskPolicy object`

          Tool calls require user confirmation before execution.

        - `BetaManagedAgentsAutoPolicy object`

          The server decides each tool call individually: it judges, from the tool, its input, and the session content so far, whether the call is safe to execute or high-risk, and evaluates it to allow when judged safe and to deny when judged high-risk. A call the server cannot reach a judgement on evaluates to ask, or for some causes to deny, for example when the organization is out of credits or has reached a spend limit.

    - `default_config: BetaManagedAgentsMCPToolsetDefaultConfig`

      Resolved default configuration for all tools from an MCP server.

      - `enabled: boolean`

      - `permission_policy: BetaManagedAgentsAlwaysAllowPolicy or BetaManagedAgentsAlwaysAskPolicy or BetaManagedAgentsAutoPolicy`

        Permission policy for tool execution.

        - `BetaManagedAgentsAlwaysAllowPolicy object`

          Tool calls are automatically approved without user confirmation.

        - `BetaManagedAgentsAlwaysAskPolicy object`

          Tool calls require user confirmation before execution.

        - `BetaManagedAgentsAutoPolicy object`

          The server decides each tool call individually: it judges, from the tool, its input, and the session content so far, whether the call is safe to execute or high-risk, and evaluates it to allow when judged safe and to deny when judged high-risk. A call the server cannot reach a judgement on evaluates to ask, or for some causes to deny, for example when the organization is out of credits or has reached a spend limit.

    - `mcp_server_name: string`

  - `BetaManagedAgentsCustomTool object`

    A custom tool as returned in API responses.

    - `type: "custom"`

    - `description: string`

    - `input_schema: BetaManagedAgentsCustomToolInputSchema`

      JSON Schema for custom tool input parameters.

      - `type: "object"`

      - `properties: optional map[unknown] or null`

      - `required: optional array of string or null`

    - `name: string`

    - `permission_policy: optional BetaManagedAgentsAlwaysAllowPolicy or BetaManagedAgentsAlwaysAskPolicy or BetaManagedAgentsAutoPolicy`

      Permission policy for this tool. Can be absent when none was set, which means always_allow.

      - `BetaManagedAgentsAlwaysAllowPolicy object`

        Tool calls are automatically approved without user confirmation.

      - `BetaManagedAgentsAlwaysAskPolicy object`

        Tool calls require user confirmation before execution.

      - `BetaManagedAgentsAutoPolicy object`

        The server decides each tool call individually: it judges, from the tool, its input, and the session content so far, whether the call is safe to execute or high-risk, and evaluates it to allow when judged safe and to deny when judged high-risk. A call the server cannot reach a judgement on evaluates to ask, or for some causes to deny, for example when the organization is out of credits or has reached a spend limit.

  - `BetaManagedAgentsMemoryToolset20261030 object`

    The memory toolset of an agent, with every default filled in.

    - `type: "memory_toolset_20261030"`

    - `configs: array of BetaManagedAgentsMemoryToolConfig`

      The entries the request sent, in its order. Empty if it sent none.

      - `type: BetaManagedAgentsMemoryToolName`

        The same value as `name`.

        - `"memory_list"`

        - `"memory_read"`

        - `"memory_search"`

        - `"memory_write"`

        - `"memory_str_replace"`

        - `"memory_append"`

        - `"memory_delete"`

      - `enabled: boolean`

      - `name: BetaManagedAgentsMemoryToolName`

        Memory tool identifier. `memory_list`, `memory_read` and `memory_search` read. `memory_write`, `memory_str_replace`, `memory_append` and `memory_delete` write.

      - `permission_policy: BetaManagedAgentsAlwaysAllowPolicy or BetaManagedAgentsAlwaysAskPolicy or BetaManagedAgentsAutoPolicy`

        Permission policy for tool execution.

        - `BetaManagedAgentsAlwaysAllowPolicy object`

          Tool calls are automatically approved without user confirmation.

        - `BetaManagedAgentsAlwaysAskPolicy object`

          Tool calls require user confirmation before execution.

        - `BetaManagedAgentsAutoPolicy object`

          The server decides each tool call individually: it judges, from the tool, its input, and the session content so far, whether the call is safe to execute or high-risk, and evaluates it to allow when judged safe and to deny when judged high-risk. A call the server cannot reach a judgement on evaluates to ask, or for some causes to deny, for example when the organization is out of credits or has reached a spend limit.

    - `default_config: BetaManagedAgentsAgentToolsetDefaultConfig`

      Resolved default configuration for agent tools.

### Beta Managed Agents Bedrock Agent Tool Params

- `BetaManagedAgentsBedrockAgentToolParams = BetaManagedAgentsAgentToolset20260401Params or BetaManagedAgentsMCPToolsetParams or BetaManagedAgentsCustomToolParams or BetaManagedAgentsMemoryToolset20261030Params`

  Union type for tool configurations in the tools array of an agent on Amazon Bedrock.

  Amazon Bedrock does not support the `web_fetch` and `web_search` tools, so `agent_toolset_20260401` holds only `bash`, `read`, `write`, `edit`, `glob` and `grep`. A request fails with a 400 error if a `configs` entry of an `agent_toolset_20260401` tool names `web_fetch` or `web_search`, even with `enabled: false`.

  - `BetaManagedAgentsAgentToolset20260401Params object`

    Configuration for built-in agent tools. Use this to enable or disable groups of tools available to the agent.

    - `type: "agent_toolset_20260401"`

    - `configs: optional array of BetaManagedAgentsAgentToolConfigParams`

      Per-tool configuration overrides.

      - `BetaManagedAgentsBashToolConfigParams object`

        Configuration override for the bash tool.

        - `type: optional "bash"`

        - `name: "bash"`

          Must be "bash".

        - `enabled: optional boolean or null`

          Whether this tool is enabled and available to Claude. Overrides the default_config setting.

        - `permission_policy: optional BetaManagedAgentsAlwaysAllowPolicy or BetaManagedAgentsAlwaysAskPolicy or BetaManagedAgentsAutoPolicy or null`

          Permission policy for this tool. Controls whether tool calls are auto-approved or require confirmation.

          - `BetaManagedAgentsAlwaysAllowPolicy object`

            Tool calls are automatically approved without user confirmation.

            - `type: "always_allow"`

          - `BetaManagedAgentsAlwaysAskPolicy object`

            Tool calls require user confirmation before execution.

            - `type: "always_ask"`

          - `BetaManagedAgentsAutoPolicy object`

            The server decides each tool call individually: it judges, from the tool, its input, and the session content so far, whether the call is safe to execute or high-risk, and evaluates it to allow when judged safe and to deny when judged high-risk. A call the server cannot reach a judgement on evaluates to ask, or for some causes to deny, for example when the organization is out of credits or has reached a spend limit.

            - `type: "auto"`

      - `BetaManagedAgentsEditToolConfigParams object`

        Configuration override for the edit tool.

        - `type: optional "edit"`

        - `name: "edit"`

          Must be "edit".

        - `enabled: optional boolean or null`

          Whether this tool is enabled and available to Claude. Overrides the default_config setting.

        - `permission_policy: optional BetaManagedAgentsAlwaysAllowPolicy or BetaManagedAgentsAlwaysAskPolicy or BetaManagedAgentsAutoPolicy or null`

          Permission policy for this tool. Controls whether tool calls are auto-approved or require confirmation.

          - `BetaManagedAgentsAlwaysAllowPolicy object`

            Tool calls are automatically approved without user confirmation.

          - `BetaManagedAgentsAlwaysAskPolicy object`

            Tool calls require user confirmation before execution.

          - `BetaManagedAgentsAutoPolicy object`

            The server decides each tool call individually: it judges, from the tool, its input, and the session content so far, whether the call is safe to execute or high-risk, and evaluates it to allow when judged safe and to deny when judged high-risk. A call the server cannot reach a judgement on evaluates to ask, or for some causes to deny, for example when the organization is out of credits or has reached a spend limit.

      - `BetaManagedAgentsReadToolConfigParams object`

        Configuration override for the read tool.

        - `type: optional "read"`

        - `name: "read"`

          Must be "read".

        - `enabled: optional boolean or null`

          Whether this tool is enabled and available to Claude. Overrides the default_config setting.

        - `permission_policy: optional BetaManagedAgentsAlwaysAllowPolicy or BetaManagedAgentsAlwaysAskPolicy or BetaManagedAgentsAutoPolicy or null`

          Permission policy for this tool. Controls whether tool calls are auto-approved or require confirmation.

          - `BetaManagedAgentsAlwaysAllowPolicy object`

            Tool calls are automatically approved without user confirmation.

          - `BetaManagedAgentsAlwaysAskPolicy object`

            Tool calls require user confirmation before execution.

          - `BetaManagedAgentsAutoPolicy object`

            The server decides each tool call individually: it judges, from the tool, its input, and the session content so far, whether the call is safe to execute or high-risk, and evaluates it to allow when judged safe and to deny when judged high-risk. A call the server cannot reach a judgement on evaluates to ask, or for some causes to deny, for example when the organization is out of credits or has reached a spend limit.

      - `BetaManagedAgentsWriteToolConfigParams object`

        Configuration override for the write tool.

        - `type: optional "write"`

        - `name: "write"`

          Must be "write".

        - `enabled: optional boolean or null`

          Whether this tool is enabled and available to Claude. Overrides the default_config setting.

        - `permission_policy: optional BetaManagedAgentsAlwaysAllowPolicy or BetaManagedAgentsAlwaysAskPolicy or BetaManagedAgentsAutoPolicy or null`

          Permission policy for this tool. Controls whether tool calls are auto-approved or require confirmation.

          - `BetaManagedAgentsAlwaysAllowPolicy object`

            Tool calls are automatically approved without user confirmation.

          - `BetaManagedAgentsAlwaysAskPolicy object`

            Tool calls require user confirmation before execution.

          - `BetaManagedAgentsAutoPolicy object`

            The server decides each tool call individually: it judges, from the tool, its input, and the session content so far, whether the call is safe to execute or high-risk, and evaluates it to allow when judged safe and to deny when judged high-risk. A call the server cannot reach a judgement on evaluates to ask, or for some causes to deny, for example when the organization is out of credits or has reached a spend limit.

      - `BetaManagedAgentsGlobToolConfigParams object`

        Configuration override for the glob tool.

        - `type: optional "glob"`

        - `name: "glob"`

          Must be "glob".

        - `enabled: optional boolean or null`

          Whether this tool is enabled and available to Claude. Overrides the default_config setting.

        - `permission_policy: optional BetaManagedAgentsAlwaysAllowPolicy or BetaManagedAgentsAlwaysAskPolicy or BetaManagedAgentsAutoPolicy or null`

          Permission policy for this tool. Controls whether tool calls are auto-approved or require confirmation.

          - `BetaManagedAgentsAlwaysAllowPolicy object`

            Tool calls are automatically approved without user confirmation.

          - `BetaManagedAgentsAlwaysAskPolicy object`

            Tool calls require user confirmation before execution.

          - `BetaManagedAgentsAutoPolicy object`

            The server decides each tool call individually: it judges, from the tool, its input, and the session content so far, whether the call is safe to execute or high-risk, and evaluates it to allow when judged safe and to deny when judged high-risk. A call the server cannot reach a judgement on evaluates to ask, or for some causes to deny, for example when the organization is out of credits or has reached a spend limit.

      - `BetaManagedAgentsGrepToolConfigParams object`

        Configuration override for the grep tool.

        - `type: optional "grep"`

        - `name: "grep"`

          Must be "grep".

        - `enabled: optional boolean or null`

          Whether this tool is enabled and available to Claude. Overrides the default_config setting.

        - `permission_policy: optional BetaManagedAgentsAlwaysAllowPolicy or BetaManagedAgentsAlwaysAskPolicy or BetaManagedAgentsAutoPolicy or null`

          Permission policy for this tool. Controls whether tool calls are auto-approved or require confirmation.

          - `BetaManagedAgentsAlwaysAllowPolicy object`

            Tool calls are automatically approved without user confirmation.

          - `BetaManagedAgentsAlwaysAskPolicy object`

            Tool calls require user confirmation before execution.

          - `BetaManagedAgentsAutoPolicy object`

            The server decides each tool call individually: it judges, from the tool, its input, and the session content so far, whether the call is safe to execute or high-risk, and evaluates it to allow when judged safe and to deny when judged high-risk. A call the server cannot reach a judgement on evaluates to ask, or for some causes to deny, for example when the organization is out of credits or has reached a spend limit.

      - `BetaManagedAgentsWebFetchToolConfigParams object`

        Configuration override for the web_fetch tool.

        - `type: optional "web_fetch"`

        - `name: "web_fetch"`

          Must be "web_fetch".

        - `allowed_domains: optional array of string`

          Only fetch URLs whose host is one of these domains or a subdomain of one. Each entry is a plain hostname like "docs.example.com" (no scheme, port, or path). At most 64 entries; an empty list is rejected (omit the field instead). Cannot be combined with blocked_domains.

        - `blocked_domains: optional array of string`

          Never fetch URLs whose host is one of these domains or a subdomain of one. Each entry is a plain hostname like "ads.example.com" (no scheme, port, or path). At most 64 entries; an empty list is rejected (omit the field instead). Cannot be combined with allowed_domains.

        - `enabled: optional boolean or null`

          Whether this tool is enabled and available to Claude. Overrides the default_config setting.

        - `max_content_tokens: optional number or null`

          Maximum number of tokens of fetched text content to include in context per call. Does not apply to binary content such as PDFs.

          format: int32

        - `permission_policy: optional BetaManagedAgentsAlwaysAllowPolicy or BetaManagedAgentsAlwaysAskPolicy or BetaManagedAgentsAutoPolicy or null`

          Permission policy for this tool. Controls whether tool calls are auto-approved or require confirmation.

          - `BetaManagedAgentsAlwaysAllowPolicy object`

            Tool calls are automatically approved without user confirmation.

          - `BetaManagedAgentsAlwaysAskPolicy object`

            Tool calls require user confirmation before execution.

          - `BetaManagedAgentsAutoPolicy object`

            The server decides each tool call individually: it judges, from the tool, its input, and the session content so far, whether the call is safe to execute or high-risk, and evaluates it to allow when judged safe and to deny when judged high-risk. A call the server cannot reach a judgement on evaluates to ask, or for some causes to deny, for example when the organization is out of credits or has reached a spend limit.

        - `url_sources: optional BetaManagedAgentsWebFetchURLSourcesParams or null`

          Which sources contribute URLs the tool may fetch. Omit to allow every source.

          - `client_tool_results: optional BetaManagedAgentsWebFetchURLSourceToolFilterParams or null`

            Which custom tools' results contribute URLs that may be fetched: "all" (the default), "none", or an only or except list. Each name in a list must be a custom tool in the same tools array.

            - `BetaManagedAgentsWebFetchURLSourceShorthand = "all" or "none"`

              String form of a url_sources value that has no field other than its type: "all" means {"type": "all"} and "none" means {"type": "none"}.

              - `"all"`

              - `"none"`

            - `BetaManagedAgentsWebFetchURLSourceToolFilter = BetaManagedAgentsWebFetchURLSourceAll or BetaManagedAgentsWebFetchURLSourceNone or BetaManagedAgentsWebFetchURLSourceOnly or BetaManagedAgentsWebFetchURLSourceExcept`

              Which tools' results contribute URLs that may be fetched.

              - `BetaManagedAgentsWebFetchURLSourceAll object`

                Every URL from this source may be fetched. This is the default.

                - `type: "all"`

              - `BetaManagedAgentsWebFetchURLSourceNone object`

                This source contributes no URLs that may be fetched.

                - `type: "none"`

              - `BetaManagedAgentsWebFetchURLSourceOnly object`

                Only the named tools' results contribute URLs that may be fetched.

                - `type: "only"`

                - `tools: array of BetaManagedAgentsWebFetchURLSourceToolReference`

                  The tools whose results contribute. Between 1 and 128 entries, each with a different name. An empty list is rejected; use "none" to allow no tool's results.

                  - `type: "tool_reference"`

                    Must be "tool_reference".

                  - `name: string`

                    Name of the tool. Compared exactly, so upper and lower case letters are different.

                    minLength: 1, maxLength: 128

              - `BetaManagedAgentsWebFetchURLSourceExcept object`

                Every tool's results contribute URLs that may be fetched, except the named tools' results.

                - `type: "except"`

                - `tools: array of BetaManagedAgentsWebFetchURLSourceToolReference`

                  The tools whose results do not contribute. Between 1 and 128 entries, each with a different name. An empty list is rejected; use "all" to leave out no tool's results.

                  - `type: "tool_reference"`

                    Must be "tool_reference".

                  - `name: string`

                    Name of the tool. Compared exactly, so upper and lower case letters are different.

                    minLength: 1, maxLength: 128

          - `server_tool_results: optional BetaManagedAgentsWebFetchURLSourceToolFilterParams or null`

            Which of the web_search and web_fetch tools' results contribute URLs that may be fetched: "all" (the default), "none", or an only or except list. Each name in a list must be "web_search" or "web_fetch".

          - `user_input: optional BetaManagedAgentsWebFetchURLSourceUserInputParams or null`

            Whether URLs in the text of user messages may be fetched: "all" (the default) or "none".

            - `BetaManagedAgentsWebFetchURLSourceShorthand = "all" or "none"`

              String form of a url_sources value that has no field other than its type: "all" means {"type": "all"} and "none" means {"type": "none"}.

            - `BetaManagedAgentsWebFetchURLSourceUserInput = BetaManagedAgentsWebFetchURLSourceAll or BetaManagedAgentsWebFetchURLSourceNone`

              Whether URLs in the text of user messages may be fetched.

              - `BetaManagedAgentsWebFetchURLSourceAll object`

                Every URL from this source may be fetched. This is the default.

              - `BetaManagedAgentsWebFetchURLSourceNone object`

                This source contributes no URLs that may be fetched.

      - `BetaManagedAgentsWebSearchToolConfigParams object`

        Configuration override for the web_search tool.

        - `type: optional "web_search"`

        - `name: "web_search"`

          Must be "web_search".

        - `allowed_domains: optional array of string`

          Only return search results whose host is one of these domains or a subdomain of one. Each entry is a plain hostname like "docs.example.com" (no scheme or port; an optional path suffix is accepted). At most 64 entries; an empty list is rejected (omit the field instead). Cannot be combined with blocked_domains.

        - `blocked_domains: optional array of string`

          Never return search results whose host is one of these domains or a subdomain of one. Each entry is a plain hostname like "ads.example.com" (no scheme or port; an optional path suffix is accepted). At most 64 entries; an empty list is rejected (omit the field instead). Cannot be combined with allowed_domains.

        - `enabled: optional boolean or null`

          Whether this tool is enabled and available to Claude. Overrides the default_config setting.

        - `permission_policy: optional BetaManagedAgentsAlwaysAllowPolicy or BetaManagedAgentsAlwaysAskPolicy or BetaManagedAgentsAutoPolicy or null`

          Permission policy for this tool. Controls whether tool calls are auto-approved or require confirmation.

          - `BetaManagedAgentsAlwaysAllowPolicy object`

            Tool calls are automatically approved without user confirmation.

          - `BetaManagedAgentsAlwaysAskPolicy object`

            Tool calls require user confirmation before execution.

          - `BetaManagedAgentsAutoPolicy object`

            The server decides each tool call individually: it judges, from the tool, its input, and the session content so far, whether the call is safe to execute or high-risk, and evaluates it to allow when judged safe and to deny when judged high-risk. A call the server cannot reach a judgement on evaluates to ask, or for some causes to deny, for example when the organization is out of credits or has reached a spend limit.

        - `user_location: optional BetaManagedAgentsUserLocation or null`

          Approximate user location for search result localization.

          - `type: "approximate"`

            Location precision. Only "approximate" is supported.

          - `city: optional string or null`

            City name.

            minLength: 1, maxLength: 255

          - `country: optional string or null`

            Two-letter ISO 3166-1 country code, uppercase.

            pattern: ^[A-Z]{2}$

          - `region: optional string or null`

            Region or state name.

            minLength: 1, maxLength: 255

          - `timezone: optional string or null`

            IANA timezone identifier, e.g. "America/Los_Angeles".

            minLength: 1, maxLength: 255

    - `default_config: optional BetaManagedAgentsAgentToolsetDefaultConfigParams or null`

      Default configuration applied to all tools in this set.

      - `enabled: optional boolean or null`

        Whether tools are enabled and available to Claude by default. Defaults to true if not specified.

      - `permission_policy: optional BetaManagedAgentsAlwaysAllowPolicy or BetaManagedAgentsAlwaysAskPolicy or BetaManagedAgentsAutoPolicy or null`

        Default permission policy for tools. Controls whether tool calls are auto-approved or require confirmation.

        - `BetaManagedAgentsAlwaysAllowPolicy object`

          Tool calls are automatically approved without user confirmation.

        - `BetaManagedAgentsAlwaysAskPolicy object`

          Tool calls require user confirmation before execution.

        - `BetaManagedAgentsAutoPolicy object`

          The server decides each tool call individually: it judges, from the tool, its input, and the session content so far, whether the call is safe to execute or high-risk, and evaluates it to allow when judged safe and to deny when judged high-risk. A call the server cannot reach a judgement on evaluates to ask, or for some causes to deny, for example when the organization is out of credits or has reached a spend limit.

  - `BetaManagedAgentsMCPToolsetParams object`

    Configuration for tools from an MCP server defined in `mcp_servers`.

    - `type: "mcp_toolset"`

    - `mcp_server_name: string`

      Name of the MCP server. Must match a server name from the mcp_servers array. 1-255 characters.

      minLength: 1, maxLength: 255

    - `configs: optional array of BetaManagedAgentsMCPToolConfigParams`

      Per-tool configuration overrides.

      - `name: string`

        Name of the MCP tool to configure. 1-128 characters.

        minLength: 1, maxLength: 128

      - `enabled: optional boolean or null`

        Whether this tool is enabled. Overrides the `default_config` setting.

      - `permission_policy: optional BetaManagedAgentsAlwaysAllowPolicy or BetaManagedAgentsAlwaysAskPolicy or BetaManagedAgentsAutoPolicy or null`

        Permission policy for this tool. Overrides the `default_config` setting.

        - `BetaManagedAgentsAlwaysAllowPolicy object`

          Tool calls are automatically approved without user confirmation.

        - `BetaManagedAgentsAlwaysAskPolicy object`

          Tool calls require user confirmation before execution.

        - `BetaManagedAgentsAutoPolicy object`

          The server decides each tool call individually: it judges, from the tool, its input, and the session content so far, whether the call is safe to execute or high-risk, and evaluates it to allow when judged safe and to deny when judged high-risk. A call the server cannot reach a judgement on evaluates to ask, or for some causes to deny, for example when the organization is out of credits or has reached a spend limit.

    - `default_config: optional BetaManagedAgentsMCPToolsetDefaultConfigParams or null`

      Default configuration for all tools from this server.

      - `enabled: optional boolean or null`

        Whether tools are enabled by default. Defaults to true if not specified.

      - `permission_policy: optional BetaManagedAgentsAlwaysAllowPolicy or BetaManagedAgentsAlwaysAskPolicy or BetaManagedAgentsAutoPolicy or null`

        Default permission policy for tools from this server.

        - `BetaManagedAgentsAlwaysAllowPolicy object`

          Tool calls are automatically approved without user confirmation.

        - `BetaManagedAgentsAlwaysAskPolicy object`

          Tool calls require user confirmation before execution.

        - `BetaManagedAgentsAutoPolicy object`

          The server decides each tool call individually: it judges, from the tool, its input, and the session content so far, whether the call is safe to execute or high-risk, and evaluates it to allow when judged safe and to deny when judged high-risk. A call the server cannot reach a judgement on evaluates to ask, or for some causes to deny, for example when the organization is out of credits or has reached a spend limit.

  - `BetaManagedAgentsCustomToolParams object`

    A custom tool that the API client runs rather than the agent. Calls reach the client as `agent.custom_tool_use` events, and each event says what the client does next. The tool's `permission_policy` sets how the server decides each call: it allows the call (`always_allow`), asks for a `user.tool_confirmation` first (`always_ask`), or judges each call and can allow it, ask or refuse it (`auto`).

    - `type: "custom"`

    - `description: string`

      Description of what the tool does, shown to the agent to help it decide when to use the tool.

      minLength: 1

    - `input_schema: BetaManagedAgentsCustomToolInputSchema`

      JSON Schema defining the expected input parameters for the tool.

      - `type: "object"`

      - `properties: optional map[unknown] or null`

      - `required: optional array of string or null`

    - `name: string`

      Unique name for the tool. 1-128 characters; letters, digits, underscores, and hyphens.

      minLength: 1, maxLength: 128, pattern: ^[a-zA-Z0-9_-]{1,128}$

    - `permission_policy: optional BetaManagedAgentsAlwaysAllowPolicy or BetaManagedAgentsAlwaysAskPolicy or BetaManagedAgentsAutoPolicy or null`

      Permission policy for this tool, evaluated by the server for each call. The decision is in `evaluated_permission` on the call's `agent.custom_tool_use` event. On allow the client runs the tool and sends `user.custom_tool_result`. On ask the client first answers with `user.tool_confirmation` naming the event id and, if it allowed the call, runs the tool and sends `user.custom_tool_result` for the same id. On deny the client does not run the tool: the server closes the call with an error result itself, any result the client sends for that id has no effect, and the agent continues. Defaults to always_allow.

      - `BetaManagedAgentsAlwaysAllowPolicy object`

        Tool calls are automatically approved without user confirmation.

      - `BetaManagedAgentsAlwaysAskPolicy object`

        Tool calls require user confirmation before execution.

      - `BetaManagedAgentsAutoPolicy object`

        The server decides each tool call individually: it judges, from the tool, its input, and the session content so far, whether the call is safe to execute or high-risk, and evaluates it to allow when judged safe and to deny when judged high-risk. A call the server cannot reach a judgement on evaluates to ask, or for some causes to deny, for example when the organization is out of credits or has reached a spend limit.

  - `BetaManagedAgentsMemoryToolset20261030Params object`

    Gives an agent the memory tools, through which it reads and writes the memory stores attached to its session. An entry with `type` alone enables every memory tool with `always_allow`.

    A thread is offered a memory tool only if its own agent's entry enables it and the session has a `memory_store` resource. A writing tool also needs a store attached `read_write`.

    - `type: "memory_toolset_20261030"`

    - `configs: optional array of BetaManagedAgentsMemoryToolConfigParams or null`

      Per-tool configuration overrides. Null is treated as an empty array.

      - `type: optional BetaManagedAgentsMemoryToolName`

        Optional. Must equal `name`.

        - `"memory_list"`

        - `"memory_read"`

        - `"memory_search"`

        - `"memory_write"`

        - `"memory_str_replace"`

        - `"memory_append"`

        - `"memory_delete"`

      - `name: BetaManagedAgentsMemoryToolName`

        The memory tool this entry configures. At most one entry per tool.

      - `enabled: optional boolean or null`

        Whether this tool is enabled and available to Claude. Overrides the default_config setting.

      - `permission_policy: optional BetaManagedAgentsAlwaysAllowPolicy or BetaManagedAgentsAlwaysAskPolicy or BetaManagedAgentsAutoPolicy or null`

        Permission policy for this tool. Overrides the default_config setting.

        - `BetaManagedAgentsAlwaysAllowPolicy object`

          Tool calls are automatically approved without user confirmation.

        - `BetaManagedAgentsAlwaysAskPolicy object`

          Tool calls require user confirmation before execution.

        - `BetaManagedAgentsAutoPolicy object`

          The server decides each tool call individually: it judges, from the tool, its input, and the session content so far, whether the call is safe to execute or high-risk, and evaluates it to allow when judged safe and to deny when judged high-risk. A call the server cannot reach a judgement on evaluates to ask, or for some causes to deny, for example when the organization is out of credits or has reached a spend limit.

    - `default_config: optional BetaManagedAgentsAgentToolsetDefaultConfigParams or null`

      Default configuration applied to all tools in this set. Defaults: `enabled` true, `permission_policy` `always_allow`.

### Beta Managed Agents Bedrock Execution Identity

- `BetaManagedAgentsBedrockExecutionIdentity = BetaManagedAgentsAWSRoleExecutionIdentity`

  An IAM role that a session runs as, as shown in API responses.

  - `BetaManagedAgentsAWSRoleExecutionIdentity object`

    An AWS IAM role principal as returned in API responses.

    - `type: "aws_role"`

    - `role_arn: string`

      The IAM role's ARN.

### Beta Managed Agents Bedrock Execution Identity Params

- `BetaManagedAgentsBedrockExecutionIdentityParams = BetaManagedAgentsAWSRoleExecutionIdentityParams`

  An IAM role that a session runs as on Amazon Bedrock.

  - `BetaManagedAgentsAWSRoleExecutionIdentityParams object`

    An AWS IAM role principal.

    - `type: "aws_role"`

    - `role_arn: string`

      The IAM role's ARN, e.g. "arn:aws:iam::123456789012:role/my-agent-runner". Maximum 2048 characters.

      maxLength: 2048, pattern: ^arn:aws(-[a-z]+)*:iam::[0-9]{12}:role/[\w+=,.@/-]+$

### Beta Managed Agents Bedrock Model Config Params

- `BetaManagedAgentsBedrockModelConfigParams object`

  An object that defines additional configuration control over model use

  - `id: string`

    The inference profile ID of the model, such as `us.anthropic.claude-sonnet-5-5`.

    minLength: 1, maxLength: 256

  - `effort: optional "low" or "medium" or "high" or 2 more or BetaManagedAgentsEffortLow or BetaManagedAgentsEffortMedium or 3 more or null`

    How hard Claude works on each inference call. Accepts a bare level string (`"high"`) or `{"type": "high"}`. When omitted, the model's default level applies, if the model has one. An agent update that omits it and sends the stored model ID keeps the stored level, if the model still accepts that level.

    - `"low"`

      Low effort. Favors latency over reasoning depth.

    - `"medium"`

      Medium effort. Balances latency and reasoning depth.

    - `"high"`

      High effort. Favors reasoning depth.

    - `"xhigh"`

      Extra-high effort. Not all models accept this level.

    - `"max"`

      Maximum effort. Favors reasoning depth over latency.

    - `BetaManagedAgentsEffortLow object`

      Low effort. Favors latency over reasoning depth.

      - `type: "low"`

    - `BetaManagedAgentsEffortMedium object`

      Medium effort. Balances latency and reasoning depth.

      - `type: "medium"`

    - `BetaManagedAgentsEffortHigh object`

      High effort. Favors reasoning depth.

      - `type: "high"`

    - `BetaManagedAgentsEffortXHigh object`

      Extra-high effort. Not all models accept this level.

      - `type: "xhigh"`

    - `BetaManagedAgentsEffortMax object`

      Maximum effort. Favors reasoning depth over latency.

      - `type: "max"`

### Beta Managed Agents Bedrock Multiagent

- `BetaManagedAgentsBedrockMultiagent = BetaManagedAgentsBedrockMultiagentCoordinator`

  Resolved multiagent orchestration configuration as returned on an `agent` on Amazon Bedrock.

  - `BetaManagedAgentsBedrockMultiagentCoordinator object`

    Resolved coordinator topology with a concrete agent roster.

    - `type: "coordinator"`

    - `agents: array of BetaManagedAgentsBedrockMultiagentRosterEntry`

      Agents the coordinator may spawn as session threads, each resolved to a specific version.

      - `BetaManagedAgentsAgentReference object`

        A resolved agent reference with a concrete version.

        - `type: "agent"`

        - `id: string`

        - `version: number`

          format: int32

### Beta Managed Agents Bedrock Multiagent Coordinator

- `BetaManagedAgentsBedrockMultiagentCoordinator object`

  Resolved coordinator topology with a concrete agent roster.

  - `type: "coordinator"`

  - `agents: array of BetaManagedAgentsBedrockMultiagentRosterEntry`

    Agents the coordinator may spawn as session threads, each resolved to a specific version.

    - `BetaManagedAgentsAgentReference object`

      A resolved agent reference with a concrete version.

      - `type: "agent"`

      - `id: string`

      - `version: number`

        format: int32

### Beta Managed Agents Bedrock Multiagent Coordinator Params

- `BetaManagedAgentsBedrockMultiagentCoordinatorParams object`

  A coordinator topology: the session's primary thread orchestrates work by spawning session threads, each running an agent drawn from the `agents` roster.

  - `type: "coordinator"`

  - `agents: array of BetaManagedAgentsBedrockMultiagentRosterEntryParams`

    Agents the coordinator may spawn as session threads. 1–20 entries. Each entry is an agent ID string, a versioned `{"type":"agent","id","version"}` reference, or `{"type":"self"}` to allow recursive self-invocation. Entries must reference distinct agents (after resolving `self` and string forms); at most one `self`. No two entries can name agents with the same name, in any letter case. Referenced agents must exist, must not be archived, and must not themselves have `multiagent` set (depth limit 1).

    - `string`

    - `BetaManagedAgentsAgentParams object`

      Specification for an Agent. Provide a specific `version` or use the short-form `agent="agent_id"` for the most recent version

      - `type: "agent"`

      - `id: string`

        The `agent` ID.

        minLength: 1, maxLength: 128

      - `version: optional number`

        The specific `agent` version to use. Omit to use the latest version. Must be at least 1 if specified.

        format: int32

    - `BetaManagedAgentsMultiagentSelfParams object`

      Sentinel roster entry meaning "the agent that owns this configuration". Resolved server-side to a concrete agent reference.

      - `type: "self"`

### Beta Managed Agents Bedrock Multiagent Params

- `BetaManagedAgentsBedrockMultiagentParams = BetaManagedAgentsBedrockMultiagentCoordinatorParams`

  Multiagent orchestration configuration for an `agent` on Amazon Bedrock.

  - `BetaManagedAgentsBedrockMultiagentCoordinatorParams object`

    A coordinator topology: the session's primary thread orchestrates work by spawning session threads, each running an agent drawn from the `agents` roster.

    - `type: "coordinator"`

    - `agents: array of BetaManagedAgentsBedrockMultiagentRosterEntryParams`

      Agents the coordinator may spawn as session threads. 1–20 entries. Each entry is an agent ID string, a versioned `{"type":"agent","id","version"}` reference, or `{"type":"self"}` to allow recursive self-invocation. Entries must reference distinct agents (after resolving `self` and string forms); at most one `self`. No two entries can name agents with the same name, in any letter case. Referenced agents must exist, must not be archived, and must not themselves have `multiagent` set (depth limit 1).

      - `string`

      - `BetaManagedAgentsAgentParams object`

        Specification for an Agent. Provide a specific `version` or use the short-form `agent="agent_id"` for the most recent version

        - `type: "agent"`

        - `id: string`

          The `agent` ID.

          minLength: 1, maxLength: 128

        - `version: optional number`

          The specific `agent` version to use. Omit to use the latest version. Must be at least 1 if specified.

          format: int32

      - `BetaManagedAgentsMultiagentSelfParams object`

        Sentinel roster entry meaning "the agent that owns this configuration". Resolved server-side to a concrete agent reference.

        - `type: "self"`

### Beta Managed Agents Bedrock Multiagent Roster Entry

- `BetaManagedAgentsBedrockMultiagentRosterEntry = BetaManagedAgentsAgentReference`

  A resolved multiagent roster entry.

  - `BetaManagedAgentsAgentReference object`

    A resolved agent reference with a concrete version.

    - `type: "agent"`

    - `id: string`

    - `version: number`

      format: int32

### Beta Managed Agents Bedrock Multiagent Roster Entry Params

- `BetaManagedAgentsBedrockMultiagentRosterEntryParams = string or BetaManagedAgentsAgentParams or BetaManagedAgentsMultiagentSelfParams`

  An entry in a multiagent roster: an agent ID string, a versioned agent reference, or `self`.

  - `string`

  - `BetaManagedAgentsAgentParams object`

    Specification for an Agent. Provide a specific `version` or use the short-form `agent="agent_id"` for the most recent version

    - `type: "agent"`

    - `id: string`

      The `agent` ID.

      minLength: 1, maxLength: 128

    - `version: optional number`

      The specific `agent` version to use. Omit to use the latest version. Must be at least 1 if specified.

      format: int32

  - `BetaManagedAgentsMultiagentSelfParams object`

    Sentinel roster entry meaning "the agent that owns this configuration". Resolved server-side to a concrete agent reference.

    - `type: "self"`

### Beta Managed Agents Caller Identity

- `BetaManagedAgentsCallerIdentity = BetaManagedAgentsPersonActor or BetaManagedAgentsRoleActor or BetaManagedAgentsIAMUserActor or BetaManagedAgentsRootUserActor`

  The caller that made a request: a person, an IAM role, an IAM user or an AWS account's root user. Treat a `type` you don't know as an unknown caller.

  - `BetaManagedAgentsPersonActor object`

    A person who signed in through an identity provider.

    - `type: "person_actor"`

    - `issuer: string`

      The person's identity provider.

      maxLength: 512

    - `subject: string`

      The person's subject at that identity provider.

      maxLength: 1024

  - `BetaManagedAgentsRoleActor object`

    An IAM role.

    - `type: "role_actor"`

    - `arn: string`

      The IAM role's ARN.

      maxLength: 768

    - `role_id: string`

      The IAM role's unique ID.

      maxLength: 128

  - `BetaManagedAgentsIAMUserActor object`

    An IAM user.

    - `type: "iam_user_actor"`

    - `arn: string`

      The IAM user's ARN at the time of the request. Renaming the user changes its ARN and not its ID.

      maxLength: 768

    - `iam_user_id: string`

      The IAM user's unique ID.

      maxLength: 128

  - `BetaManagedAgentsRootUserActor object`

    The root user of an AWS account.

    - `type: "root_user_actor"`

    - `arn: string`

      The root user's ARN.

      maxLength: 768

### Beta Managed Agents Gateway MCP Server

- `BetaManagedAgentsGatewayMCPServer = BetaManagedAgentsAWSAgentCoreGatewayMCPServer`

  MCP server connection through a gateway as returned in API responses.

  - `BetaManagedAgentsAWSAgentCoreGatewayMCPServer object`

    MCP server connection through an Amazon Bedrock AgentCore gateway as returned in API responses.

    - `type: "aws_agentcore_gateway"`

    - `gateway_arn: string`

      ARN of the gateway.

    - `name: string`

      Unique name of this server, referenced by mcp_toolset configurations.

### Beta Managed Agents Gateway MCP Server Params

- `BetaManagedAgentsGatewayMCPServerParams = BetaManagedAgentsAWSAgentCoreGatewayMCPServerParams`

  MCP server connection through a gateway.

  - `BetaManagedAgentsAWSAgentCoreGatewayMCPServerParams object`

    MCP server connection through an Amazon Bedrock AgentCore gateway.

    - `type: "aws_agentcore_gateway"`

    - `gateway_arn: string`

      ARN of the gateway. Each server of an agent names a different gateway.

      minLength: 1, maxLength: 2048, pattern: ^arn:aws:bedrock-agentcore:[a-z]{2}(-[a-z]+)+-[0-9]:[0-9]{12}:gateway/([0-9a-z]-?){1,48}-[0-9a-z]{10}$

    - `name: string`

      Unique name for this server, referenced by mcp_toolset configurations. 1-255 characters.

      minLength: 1, maxLength: 255

### Beta Managed Agents IAM User Actor

- `BetaManagedAgentsIAMUserActor object`

  An IAM user.

  - `type: "iam_user_actor"`

  - `arn: string`

    The IAM user's ARN at the time of the request. Renaming the user changes its ARN and not its ID.

    maxLength: 768

  - `iam_user_id: string`

    The IAM user's unique ID.

    maxLength: 128

### Beta Managed Agents Memory Tool Config

- `BetaManagedAgentsMemoryToolConfig object`

  Configuration for a specific memory tool, with every default filled in.

  - `type: BetaManagedAgentsMemoryToolName`

    The same value as `name`.

    - `"memory_list"`

    - `"memory_read"`

    - `"memory_search"`

    - `"memory_write"`

    - `"memory_str_replace"`

    - `"memory_append"`

    - `"memory_delete"`

  - `enabled: boolean`

  - `name: BetaManagedAgentsMemoryToolName`

    Memory tool identifier. `memory_list`, `memory_read` and `memory_search` read. `memory_write`, `memory_str_replace`, `memory_append` and `memory_delete` write.

  - `permission_policy: BetaManagedAgentsAlwaysAllowPolicy or BetaManagedAgentsAlwaysAskPolicy or BetaManagedAgentsAutoPolicy`

    Permission policy for tool execution.

    - `BetaManagedAgentsAlwaysAllowPolicy object`

      Tool calls are automatically approved without user confirmation.

      - `type: "always_allow"`

    - `BetaManagedAgentsAlwaysAskPolicy object`

      Tool calls require user confirmation before execution.

      - `type: "always_ask"`

    - `BetaManagedAgentsAutoPolicy object`

      The server decides each tool call individually: it judges, from the tool, its input, and the session content so far, whether the call is safe to execute or high-risk, and evaluates it to allow when judged safe and to deny when judged high-risk. A call the server cannot reach a judgement on evaluates to ask, or for some causes to deny, for example when the organization is out of credits or has reached a spend limit.

      - `type: "auto"`

### Beta Managed Agents Memory Tool Config Params

- `BetaManagedAgentsMemoryToolConfigParams object`

  Configuration override for a specific memory tool.

  - `type: optional BetaManagedAgentsMemoryToolName`

    Optional. Must equal `name`.

    - `"memory_list"`

    - `"memory_read"`

    - `"memory_search"`

    - `"memory_write"`

    - `"memory_str_replace"`

    - `"memory_append"`

    - `"memory_delete"`

  - `name: BetaManagedAgentsMemoryToolName`

    The memory tool this entry configures. At most one entry per tool.

  - `enabled: optional boolean or null`

    Whether this tool is enabled and available to Claude. Overrides the default_config setting.

  - `permission_policy: optional BetaManagedAgentsAlwaysAllowPolicy or BetaManagedAgentsAlwaysAskPolicy or BetaManagedAgentsAutoPolicy or null`

    Permission policy for this tool. Overrides the default_config setting.

    - `BetaManagedAgentsAlwaysAllowPolicy object`

      Tool calls are automatically approved without user confirmation.

      - `type: "always_allow"`

    - `BetaManagedAgentsAlwaysAskPolicy object`

      Tool calls require user confirmation before execution.

      - `type: "always_ask"`

    - `BetaManagedAgentsAutoPolicy object`

      The server decides each tool call individually: it judges, from the tool, its input, and the session content so far, whether the call is safe to execute or high-risk, and evaluates it to allow when judged safe and to deny when judged high-risk. A call the server cannot reach a judgement on evaluates to ask, or for some causes to deny, for example when the organization is out of credits or has reached a spend limit.

      - `type: "auto"`

### Beta Managed Agents Memory Tool Name

- `BetaManagedAgentsMemoryToolName = "memory_list" or "memory_read" or "memory_search" or 4 more`

  Memory tool identifier. `memory_list`, `memory_read` and `memory_search` read. `memory_write`, `memory_str_replace`, `memory_append` and `memory_delete` write.

  - `"memory_list"`

  - `"memory_read"`

  - `"memory_search"`

  - `"memory_write"`

  - `"memory_str_replace"`

  - `"memory_append"`

  - `"memory_delete"`

### Beta Managed Agents Memory Toolset20261030

- `BetaManagedAgentsMemoryToolset20261030 object`

  The memory toolset of an agent, with every default filled in.

  - `type: "memory_toolset_20261030"`

  - `configs: array of BetaManagedAgentsMemoryToolConfig`

    The entries the request sent, in its order. Empty if it sent none.

    - `type: BetaManagedAgentsMemoryToolName`

      The same value as `name`.

      - `"memory_list"`

      - `"memory_read"`

      - `"memory_search"`

      - `"memory_write"`

      - `"memory_str_replace"`

      - `"memory_append"`

      - `"memory_delete"`

    - `enabled: boolean`

    - `name: BetaManagedAgentsMemoryToolName`

      Memory tool identifier. `memory_list`, `memory_read` and `memory_search` read. `memory_write`, `memory_str_replace`, `memory_append` and `memory_delete` write.

    - `permission_policy: BetaManagedAgentsAlwaysAllowPolicy or BetaManagedAgentsAlwaysAskPolicy or BetaManagedAgentsAutoPolicy`

      Permission policy for tool execution.

      - `BetaManagedAgentsAlwaysAllowPolicy object`

        Tool calls are automatically approved without user confirmation.

        - `type: "always_allow"`

      - `BetaManagedAgentsAlwaysAskPolicy object`

        Tool calls require user confirmation before execution.

        - `type: "always_ask"`

      - `BetaManagedAgentsAutoPolicy object`

        The server decides each tool call individually: it judges, from the tool, its input, and the session content so far, whether the call is safe to execute or high-risk, and evaluates it to allow when judged safe and to deny when judged high-risk. A call the server cannot reach a judgement on evaluates to ask, or for some causes to deny, for example when the organization is out of credits or has reached a spend limit.

        - `type: "auto"`

  - `default_config: BetaManagedAgentsAgentToolsetDefaultConfig`

    Resolved default configuration for agent tools.

    - `enabled: boolean`

    - `permission_policy: BetaManagedAgentsAlwaysAllowPolicy or BetaManagedAgentsAlwaysAskPolicy or BetaManagedAgentsAutoPolicy`

      Permission policy for tool execution.

      - `BetaManagedAgentsAlwaysAllowPolicy object`

        Tool calls are automatically approved without user confirmation.

      - `BetaManagedAgentsAlwaysAskPolicy object`

        Tool calls require user confirmation before execution.

      - `BetaManagedAgentsAutoPolicy object`

        The server decides each tool call individually: it judges, from the tool, its input, and the session content so far, whether the call is safe to execute or high-risk, and evaluates it to allow when judged safe and to deny when judged high-risk. A call the server cannot reach a judgement on evaluates to ask, or for some causes to deny, for example when the organization is out of credits or has reached a spend limit.

### Beta Managed Agents Memory Toolset20261030 Params

- `BetaManagedAgentsMemoryToolset20261030Params object`

  Gives an agent the memory tools, through which it reads and writes the memory stores attached to its session. An entry with `type` alone enables every memory tool with `always_allow`.

  A thread is offered a memory tool only if its own agent's entry enables it and the session has a `memory_store` resource. A writing tool also needs a store attached `read_write`.

  - `type: "memory_toolset_20261030"`

  - `configs: optional array of BetaManagedAgentsMemoryToolConfigParams or null`

    Per-tool configuration overrides. Null is treated as an empty array.

    - `type: optional BetaManagedAgentsMemoryToolName`

      Optional. Must equal `name`.

      - `"memory_list"`

      - `"memory_read"`

      - `"memory_search"`

      - `"memory_write"`

      - `"memory_str_replace"`

      - `"memory_append"`

      - `"memory_delete"`

    - `name: BetaManagedAgentsMemoryToolName`

      The memory tool this entry configures. At most one entry per tool.

    - `enabled: optional boolean or null`

      Whether this tool is enabled and available to Claude. Overrides the default_config setting.

    - `permission_policy: optional BetaManagedAgentsAlwaysAllowPolicy or BetaManagedAgentsAlwaysAskPolicy or BetaManagedAgentsAutoPolicy or null`

      Permission policy for this tool. Overrides the default_config setting.

      - `BetaManagedAgentsAlwaysAllowPolicy object`

        Tool calls are automatically approved without user confirmation.

        - `type: "always_allow"`

      - `BetaManagedAgentsAlwaysAskPolicy object`

        Tool calls require user confirmation before execution.

        - `type: "always_ask"`

      - `BetaManagedAgentsAutoPolicy object`

        The server decides each tool call individually: it judges, from the tool, its input, and the session content so far, whether the call is safe to execute or high-risk, and evaluates it to allow when judged safe and to deny when judged high-risk. A call the server cannot reach a judgement on evaluates to ask, or for some causes to deny, for example when the organization is out of credits or has reached a spend limit.

        - `type: "auto"`

  - `default_config: optional BetaManagedAgentsAgentToolsetDefaultConfigParams or null`

    Default configuration applied to all tools in this set. Defaults: `enabled` true, `permission_policy` `always_allow`.

    - `enabled: optional boolean or null`

      Whether tools are enabled and available to Claude by default. Defaults to true if not specified.

    - `permission_policy: optional BetaManagedAgentsAlwaysAllowPolicy or BetaManagedAgentsAlwaysAskPolicy or BetaManagedAgentsAutoPolicy or null`

      Default permission policy for tools. Controls whether tool calls are auto-approved or require confirmation.

      - `BetaManagedAgentsAlwaysAllowPolicy object`

        Tool calls are automatically approved without user confirmation.

      - `BetaManagedAgentsAlwaysAskPolicy object`

        Tool calls require user confirmation before execution.

      - `BetaManagedAgentsAutoPolicy object`

        The server decides each tool call individually: it judges, from the tool, its input, and the session content so far, whether the call is safe to execute or high-risk, and evaluates it to allow when judged safe and to deny when judged high-risk. A call the server cannot reach a judgement on evaluates to ask, or for some causes to deny, for example when the organization is out of credits or has reached a spend limit.

### Beta Managed Agents Person Actor

- `BetaManagedAgentsPersonActor object`

  A person who signed in through an identity provider.

  - `type: "person_actor"`

  - `issuer: string`

    The person's identity provider.

    maxLength: 512

  - `subject: string`

    The person's subject at that identity provider.

    maxLength: 1024

### Beta Managed Agents Role Actor

- `BetaManagedAgentsRoleActor object`

  An IAM role.

  - `type: "role_actor"`

  - `arn: string`

    The IAM role's ARN.

    maxLength: 768

  - `role_id: string`

    The IAM role's unique ID.

    maxLength: 128

### Beta Managed Agents Root User Actor

- `BetaManagedAgentsRootUserActor object`

  The root user of an AWS account.

  - `type: "root_user_actor"`

  - `arn: string`

    The root user's ARN.

    maxLength: 768

### Beta Managed Agents S3 Mount Skill

- `BetaManagedAgentsS3MountSkill object`

  An S3 folder that contains skills, as returned in API responses.

  - `type: "s3_mount"`

  - `mount_path: string`

    Where the folder is mounted in the sandbox.

  - `region: string`

    AWS Region of the bucket.

  - `s3_uri: string`

    The S3 folder, with exactly one trailing `/`. `{session_id}` is returned as written.

### Beta Managed Agents S3 Mount Skill Params

- `BetaManagedAgentsS3MountSkillParams object`

  An S3 folder that contains skills. It is mounted read-only at `mount_path` each time the session's sandbox starts. If S3 folders and files are not turned on for your account, any request that names this entry fails with a 400 error: ask your AWS contact. The session's `environment_id` must name an AgentCore Runtime on platform version V2, or an endpoint of one, and that runtime's image must be able to mount S3 folders (the Claude Managed Agents for Amazon Bedrock guide shows how to build one). Otherwise the create-session request fails with a 400 error, or every start of the sandbox fails with `s3_mount_error`. The session's agent must have the `read` tool enabled. The sandbox's execution role must be able to list and read the folder. That role is not the one in `execution_identity`.

  - `type: "s3_mount"`

  - `mount_path: string`

    Where the folder is mounted in the sandbox: a path under `/mnt/` of letters, digits, `.`, `_`, `-` and `/`, with no empty, "." or ".." segment and no trailing `/`. Up to 1024 characters, and up to 255 characters in each segment. A segment is the text between two `/`, or the text after the last `/`. Not `/mnt/workspace`, `/mnt/memory`, or anything under either.

    maxLength: 1024, pattern: ^/mnt(/[A-Za-z0-9._-]+)+$

  - `region: string`

    AWS Region of the bucket, such as `us-east-1`.

    minLength: 1, maxLength: 32, pattern: ^[a-z]{2}(-[a-z]+)+-[0-9]+$

  - `s3_uri: string`

    The S3 folder, as `s3://bucket/folder/` with one or more folder names. Up to 1024 characters, with any `{session_id}` filled in. The bucket must be a general purpose bucket. Use the bucket's name, not an access point alias. A folder name can be the template variable `{session_id}`. Send those characters as written: the service replaces them with each session's own ID when that session is created.

    maxLength: 1024, pattern: ^s3://[a-z0-9][a-z0-9.-]{1,61}[a-z0-9](/(\{session_id\}|[A-Za-z0-9][A-Za-z0-9._-]{0,254}))+/?$

### Beta Managed Agents Sandbox Path Skill

- `BetaManagedAgentsSandboxPathSkill object`

  A folder in the session's sandbox that contains skills, as returned in API responses.

  - `type: "sandbox_path"`

  - `path: string`

    Absolute path of the folder.

### Beta Managed Agents Sandbox Path Skill Params

- `BetaManagedAgentsSandboxPathSkillParams object`

  A folder in the session's sandbox that contains skills. The session's agent must have the `read` tool enabled.

  - `type: "sandbox_path"`

  - `path: string`

    Absolute path of the folder. Up to 1024 printable ASCII characters, with no ".." segment and no template variable. Not `/mnt/memory` or anything under it, because sessions write there.

    minLength: 1, maxLength: 1024, pattern: ^/[\x20-\x7E]*$

### Beta Managed Agents Sandbox Skill

- `BetaManagedAgentsSandboxSkill = BetaManagedAgentsSandboxPathSkill or BetaManagedAgentsS3MountSkill`

  A folder of skills for the session's sandbox, as returned in API responses.

  - `BetaManagedAgentsSandboxPathSkill object`

    A folder in the session's sandbox that contains skills, as returned in API responses.

    - `type: "sandbox_path"`

    - `path: string`

      Absolute path of the folder.

  - `BetaManagedAgentsS3MountSkill object`

    An S3 folder that contains skills, as returned in API responses.

    - `type: "s3_mount"`

    - `mount_path: string`

      Where the folder is mounted in the sandbox.

    - `region: string`

      AWS Region of the bucket.

    - `s3_uri: string`

      The S3 folder, with exactly one trailing `/`. `{session_id}` is returned as written.

### Beta Managed Agents Sandbox Skill Params

- `BetaManagedAgentsSandboxSkillParams = BetaManagedAgentsSandboxPathSkillParams or BetaManagedAgentsS3MountSkillParams`

  A folder of skills for the session's sandbox. If the folder holds a `SKILL.md` file, it is one skill. Otherwise, each direct subfolder that holds a `SKILL.md` file is a skill. The model gets a list of the skills only if the session's agent has the `bash` tool enabled. The service runs a fixed command in the sandbox to make the list, and it never asks the client to confirm that command. Only the `bash` settings on the session's agent count, and they apply to every agent in that agent's `multiagent` roster. The list can be missing when the sandbox is slow to start, or when those settings change to allow it only after the session's first model request. Without the list of skills, the model gets only the folder's path, and it must find the skills itself.

  - `BetaManagedAgentsSandboxPathSkillParams object`

    A folder in the session's sandbox that contains skills. The session's agent must have the `read` tool enabled.

    - `type: "sandbox_path"`

    - `path: string`

      Absolute path of the folder. Up to 1024 printable ASCII characters, with no ".." segment and no template variable. Not `/mnt/memory` or anything under it, because sessions write there.

      minLength: 1, maxLength: 1024, pattern: ^/[\x20-\x7E]*$

  - `BetaManagedAgentsS3MountSkillParams object`

    An S3 folder that contains skills. It is mounted read-only at `mount_path` each time the session's sandbox starts. If S3 folders and files are not turned on for your account, any request that names this entry fails with a 400 error: ask your AWS contact. The session's `environment_id` must name an AgentCore Runtime on platform version V2, or an endpoint of one, and that runtime's image must be able to mount S3 folders (the Claude Managed Agents for Amazon Bedrock guide shows how to build one). Otherwise the create-session request fails with a 400 error, or every start of the sandbox fails with `s3_mount_error`. The session's agent must have the `read` tool enabled. The sandbox's execution role must be able to list and read the folder. That role is not the one in `execution_identity`.

    - `type: "s3_mount"`

    - `mount_path: string`

      Where the folder is mounted in the sandbox: a path under `/mnt/` of letters, digits, `.`, `_`, `-` and `/`, with no empty, "." or ".." segment and no trailing `/`. Up to 1024 characters, and up to 255 characters in each segment. A segment is the text between two `/`, or the text after the last `/`. Not `/mnt/workspace`, `/mnt/memory`, or anything under either.

      maxLength: 1024, pattern: ^/mnt(/[A-Za-z0-9._-]+)+$

    - `region: string`

      AWS Region of the bucket, such as `us-east-1`.

      minLength: 1, maxLength: 32, pattern: ^[a-z]{2}(-[a-z]+)+-[0-9]+$

    - `s3_uri: string`

      The S3 folder, as `s3://bucket/folder/` with one or more folder names. Up to 1024 characters, with any `{session_id}` filled in. The bucket must be a general purpose bucket. Use the bucket's name, not an access point alias. A folder name can be the template variable `{session_id}`. Send those characters as written: the service replaces them with each session's own ID when that session is created.

      maxLength: 1024, pattern: ^s3://[a-z0-9][a-z0-9.-]{1,61}[a-z0-9](/(\{session_id\}|[A-Za-z0-9][A-Za-z0-9._-]{0,254}))+/?$

## Agents › Versions

### List Agent Versions

**GET** `/anthropic/v1/agents/{agent_id}/versions`

List Agent Versions

#### Path parameters

- `agent_id: string`

  Agent ID to list versions for.

#### Query parameters

- `limit: optional number`

  Maximum results per page. Default 20, maximum 100.

  format: int32, maximum: 100

- `page: optional string`

  Opaque pagination cursor.

#### Headers

- `"anthropic-version": optional string`

  The version of the Claude API you want to use.

  Read more about versioning and our version history [here](https://platform.claude.com/docs/en/api/versioning?sdk=http).

- `"anthropic-beta": optional array of AnthropicBeta`

  This endpoint is in beta: requests must send `managed-agents-2026-04-01` in this header.

  - `string`

  - `"computer-use-2024-10-22"`

  - `"computer-use-2025-01-24"`

  - `"output-128k-2025-02-19"`

  - `"mcp-client-2025-04-04"`

  - `"mcp-client-2025-11-20"`

  - `"dev-full-thinking-2025-05-14"`

  - `"interleaved-thinking-2025-05-14"`

  - `"code-execution-2025-05-22"`

  - `"context-1m-2025-08-07"`

  - `"context-management-2025-06-27"`

  - `"model-context-window-exceeded-2025-08-26"`

  - `"fast-mode-2026-02-01"`

  - `"output-300k-2026-03-24"`

  - `"user-profiles-2026-03-24"`

  - `"user-profiles-2026-08-18"`

  - `"user-profiles-2026-09-04"`

  - `"advisor-tool-2026-03-01"`

  - `"managed-agents-2026-04-01"`

  - `"dreaming-2026-04-21"`

  - `"thinking-token-count-2026-05-13"`

  - `"server-side-fallback-2026-06-01"`

  - `"server-side-fallback-2026-07-01"`

  - `"fallback-credit-2026-06-01"`

  - `"fallback-credit-2026-07-01"`

  - `"agent-memory-2026-07-22"`

  - `"mid-conversation-tool-changes-2026-07-01"`

  - `"compact-2026-01-12"`

  - `"computer-use-2025-11-24"`

  - `"mcp-tunnels-2026-06-22"`

  - `"structured-outputs-2025-11-13"`

  - `"task-budgets-2026-03-13"`

  - `"thinking-display-updates-2026-08-18"`

  - `"mid-conversation-output-config-2026-07-01"`

  - `"thinking-binding-controls-2026-08-01"`

  - `"mid-conversation-system-clear-at-2026-08-21"`

  - `"compact-2026-09-04"`

  - `"inline-tools-2026-09-15"`

  - `"mcp-client-2026-09-15"`

  - `"ce-plugins-2026-09-01"`

  - `"spend-limit-reads-2026-09-26"`

  - `"telemetry-destinations-2026-08-11"`

  - `"webhooks-2026-10-07"`

  - `"admin-user-sign-out-2026-10-08"`

  - `"message-threads-2026-08-12"`

  - `"analytics-usage-cost-2026-08-24"`

  - `"experimental-claude-tag-2026-10-21"`

  - `"admin-ip-allowlist-2026-10-22"`

  - `"ce-claude-code-managed-settings-2026-10-06"`

  - `"ce-connectors-2026-09-16"`

  - `"ce-project-tags-2026-10-09"`

  - `"efs-2026-10-01"`

  - `"google-managed-data-controls-2026-09-01"`

  - `"mcp-client-2026-11-21"`

  - `"platform-efs-attestation-2026-11-05"`

  - `"resumption-2026-10-08"`

  - `"thinking-display-titles-2026-12-01"`

  - `"user-profiles-billing-2026-10-01"`

#### Returns

- `data: array of BetaManagedAgentsBedrockAgentListItem`

  Agent versions.

  - `type: "agent"`

  - `id: string`

    Unique identifier of the agent.

    pattern: ^agent_(local_)?01[1-9A-HJ-NP-Za-km-z]{22}$

  - `archived_at: string or null`

    When the agent was archived. Null if not archived.

    format: date-time

  - `created_at: string`

    When version 1 was created. The same on every version.

    format: date-time

  - `model: BetaManagedAgentsBedrockAgentListItemModel`

    Model the agent uses. A list returns only the model's `id`.

    - `id: BetaManagedAgentsModel`

      The model that will power your agent.

      See [models](https://docs.anthropic.com/en/docs/models-overview) for additional details and options.

      - `"claude-opus-5-6"`

        Powerful intelligence for coding, knowledge work, and long-running agents

      - `"claude-sonnet-5-6"`

        Efficient model for coding and agents

      - `"claude-fable-5-2"`

        Built for the most ambitious work in coding, enterprise workflows, and the sciences

      - `"claude-haiku-5-5"`

        Fastest model for high-volume, real-time tasks

      - `"claude-sonnet-5-5"`

        Efficient model for coding and agents

      - `"claude-opus-5-5"`

        Powerful intelligence for coding, knowledge work, and long-running agents

      - `"claude-fable-5-1"`

        Frontier intelligence for ambitious tasks across coding, scientific discovery, and enterprise workflows

      - `"claude-sonnet-5"`

        Efficient model for coding and agents

      - `"claude-fable-5"`

        Next generation of intelligence for the hardest knowledge work and coding problems

      - `"claude-opus-5"`

        Powerful intelligence for long-running agents and coding

      - `"claude-opus-4-8"`

        Powerful intelligence for long-running agents and coding

      - `"claude-opus-4-7"`

        Powerful intelligence for long-running agents and coding

      - `"claude-opus-4-6"`

        Powerful intelligence for long-running agents and coding

      - `"claude-sonnet-4-6"`

        Best combination of speed and intelligence

      - `"claude-haiku-4-5"`

      - `"claude-haiku-4-5-20251001"`

      - `"claude-opus-4-5"`

        **Deprecated**: Will reach end-of-life on January 22, 2027. Please migrate to claude-opus-5-5. Visit https://docs.anthropic.com/en/docs/resources/model-deprecations for more information.

        Powerful intelligence for long-running agents and coding

      - `"claude-opus-4-5-20251101"`

        **Deprecated**: Will reach end-of-life on January 22, 2027. Please migrate to claude-opus-5-5. Visit https://docs.anthropic.com/en/docs/resources/model-deprecations for more information.

        Powerful intelligence for long-running agents and coding

      - `string`

  - `name: string`

    Human-readable name of the agent.

  - `resource_arn: string or null`

    ARN of the agent itself, not of an IAM role. It never changes. Null for an agent that was created without one.

    maxLength: 512

  - `updated_at: string`

    When this version was written.

    format: date-time

  - `version: number`

    The version of the agent that this item shows. In the list of agents, it is the agent's current version. In the list of an agent's versions, each item shows a different version. Starts at 1 and increments when an update changes the agent.

    format: int32

- `next_page: optional string or null`

  Opaque cursor for the next page. Null or omitted when there are no more results.

  pattern: ^page_[A-Za-z0-9_-]+$

#### Example

```bash
curl https://bedrock.$AWS_REGION.amazonaws.com/anthropic/v1/agents/$AGENT_ID/versions \
    -H 'anthropic-version: 2026-10-21' \
    -H 'anthropic-beta: managed-agents-2026-04-01' \
    --aws-sigv4 "aws:amz:$AWS_REGION:bedrock" \
    --user "$AWS_ACCESS_KEY_ID:$AWS_SECRET_ACCESS_KEY" \
    -H "x-amz-security-token: $AWS_SESSION_TOKEN"
```

##### Response (200)

```json
{
  "data": [
    {
      "id": "agent_011CZkYpogX7uDKUyvBTophP",
      "archived_at": null,
      "created_at": "2026-03-15T10:00:00Z",
      "model": {
        "id": "us.anthropic.claude-sonnet-5-5"
      },
      "name": "My First Agent",
      "resource_arn": null,
      "type": "agent",
      "updated_at": "2026-03-15T10:00:00Z",
      "version": 1
    }
  ],
  "next_page": "page_N"
}
```