---
title: Agents
url: https://platform.claude.com/docs/en/api/beta/agents
---

# Agents

See the [Amazon Bedrock version](/docs/en/api/http/beta/bedrock/agents.md) of this page.

## Create Agent

**POST** `/v1/agents`

Create Agent

### Headers

- `"anthropic-version": optional string`

  The version of the Claude API you want to use.

  Read more about versioning and our version history [here](https://platform.claude.com/docs/en/api/versioning?sdk=http).

- `"anthropic-beta": optional array of AnthropicBeta`

  This endpoint is in beta: requests must send `managed-agents-2026-04-01` in this header.

  - `string`

  - `"computer-use-2024-10-22"`

  - `"computer-use-2025-01-24"`

  - `"output-128k-2025-02-19"`

  - `"mcp-client-2025-04-04"`

  - `"mcp-client-2025-11-20"`

  - `"dev-full-thinking-2025-05-14"`

  - `"interleaved-thinking-2025-05-14"`

  - `"code-execution-2025-05-22"`

  - `"context-1m-2025-08-07"`

  - `"context-management-2025-06-27"`

  - `"model-context-window-exceeded-2025-08-26"`

  - `"fast-mode-2026-02-01"`

  - `"output-300k-2026-03-24"`

  - `"user-profiles-2026-03-24"`

  - `"user-profiles-2026-08-18"`

  - `"user-profiles-2026-09-04"`

  - `"advisor-tool-2026-03-01"`

  - `"managed-agents-2026-04-01"`

  - `"dreaming-2026-04-21"`

  - `"thinking-token-count-2026-05-13"`

  - `"server-side-fallback-2026-06-01"`

  - `"server-side-fallback-2026-07-01"`

  - `"fallback-credit-2026-06-01"`

  - `"fallback-credit-2026-07-01"`

  - `"agent-memory-2026-07-22"`

  - `"mid-conversation-tool-changes-2026-07-01"`

  - `"compact-2026-01-12"`

  - `"computer-use-2025-11-24"`

  - `"mcp-tunnels-2026-06-22"`

  - `"structured-outputs-2025-11-13"`

  - `"task-budgets-2026-03-13"`

  - `"thinking-display-updates-2026-08-18"`

  - `"mid-conversation-output-config-2026-07-01"`

  - `"thinking-binding-controls-2026-08-01"`

  - `"mid-conversation-system-clear-at-2026-08-21"`

  - `"compact-2026-09-04"`

  - `"inline-tools-2026-09-15"`

  - `"mcp-client-2026-09-15"`

  - `"ce-plugins-2026-09-01"`

  - `"spend-limit-reads-2026-09-26"`

  - `"telemetry-destinations-2026-08-11"`

  - `"webhooks-2026-10-07"`

  - `"admin-user-sign-out-2026-10-08"`

  - `"message-threads-2026-08-12"`

  - `"analytics-usage-cost-2026-08-24"`

  - `"experimental-claude-tag-2026-10-21"`

  - `"admin-ip-allowlist-2026-10-22"`

  - `"ce-claude-code-managed-settings-2026-10-06"`

  - `"ce-connectors-2026-09-16"`

  - `"ce-project-tags-2026-10-09"`

  - `"efs-2026-10-01"`

  - `"google-managed-data-controls-2026-09-01"`

  - `"mcp-client-2026-11-21"`

  - `"platform-efs-attestation-2026-11-05"`

  - `"resumption-2026-10-08"`

  - `"thinking-display-titles-2026-12-01"`

  - `"user-profiles-billing-2026-10-01"`

- `"anthropic-workspace-id": optional string`

  Optional header to select the Workspace for this request. The value is a Workspace ID (for example, `wrkspc_011CZkZaBF1tNoB5wlCeusgy`).

  Only needed for credentials that can act on more than one Workspace. A credential that belongs to a specific Workspace may omit it; if sent, it must match that Workspace.

### Body parameters

- `model: BetaManagedAgentsModel or BetaManagedAgentsModelConfigParams`

  Model identifier. Accepts the [model string](https://platform.claude.com/docs/en/about-claude/models/overview?sdk=http#latest-models-comparison), e.g. `claude-opus-5-5`, or a `model_config` object for additional configuration control

  - `BetaManagedAgentsModel = "claude-opus-5-6" or "claude-sonnet-5-6" or "claude-fable-5-2" or 15 more or string`

    The model that will power your agent.

    See [models](https://docs.anthropic.com/en/docs/models-overview) for additional details and options.

    - `"claude-opus-5-6"`

      Powerful intelligence for coding, knowledge work, and long-running agents

    - `"claude-sonnet-5-6"`

      Efficient model for coding and agents

    - `"claude-fable-5-2"`

      Built for the most ambitious work in coding, enterprise workflows, and the sciences

    - `"claude-haiku-5-5"`

      Fastest model for high-volume, real-time tasks

    - `"claude-sonnet-5-5"`

      Efficient model for coding and agents

    - `"claude-opus-5-5"`

      Powerful intelligence for coding, knowledge work, and long-running agents

    - `"claude-fable-5-1"`

      Frontier intelligence for ambitious tasks across coding, scientific discovery, and enterprise workflows

    - `"claude-sonnet-5"`

      Efficient model for coding and agents

    - `"claude-fable-5"`

      Next generation of intelligence for the hardest knowledge work and coding problems

    - `"claude-opus-5"`

      Powerful intelligence for long-running agents and coding

    - `"claude-opus-4-8"`

      Powerful intelligence for long-running agents and coding

    - `"claude-opus-4-7"`

      Powerful intelligence for long-running agents and coding

    - `"claude-opus-4-6"`

      Powerful intelligence for long-running agents and coding

    - `"claude-sonnet-4-6"`

      Best combination of speed and intelligence

    - `"claude-haiku-4-5"`

    - `"claude-haiku-4-5-20251001"`

    - `"claude-opus-4-5"`

      **Deprecated**: Will reach end-of-life on January 22, 2027. Please migrate to claude-opus-5-5. Visit https://docs.anthropic.com/en/docs/resources/model-deprecations for more information.

      Powerful intelligence for long-running agents and coding

    - `"claude-opus-4-5-20251101"`

      **Deprecated**: Will reach end-of-life on January 22, 2027. Please migrate to claude-opus-5-5. Visit https://docs.anthropic.com/en/docs/resources/model-deprecations for more information.

      Powerful intelligence for long-running agents and coding

    - `string`

  - `BetaManagedAgentsModelConfigParams object`

    An object that defines additional configuration control over model use

    - `id: BetaManagedAgentsModel`

      The model that will power your agent.

      See [models](https://docs.anthropic.com/en/docs/models-overview) for additional details and options.

    - `effort: optional "low" or "medium" or "high" or 2 more or BetaManagedAgentsEffortLow or BetaManagedAgentsEffortMedium or 3 more or null`

      How hard Claude works on each inference call. Accepts a bare level string (`"high"`) or `{"type": "high"}`. On create, omitting it resolves the per-model default; on update, omitting it leaves the stored value unchanged.

      - `"low"`

        Low effort. Favors latency over reasoning depth.

      - `"medium"`

        Medium effort. Balances latency and reasoning depth.

      - `"high"`

        High effort. Favors reasoning depth.

      - `"xhigh"`

        Extra-high effort. Not all models accept this level.

      - `"max"`

        Maximum effort. Favors reasoning depth over latency.

      - `BetaManagedAgentsEffortLow object`

        Low effort. Favors latency over reasoning depth.

        - `type: "low"`

      - `BetaManagedAgentsEffortMedium object`

        Medium effort. Balances latency and reasoning depth.

        - `type: "medium"`

      - `BetaManagedAgentsEffortHigh object`

        High effort. Favors reasoning depth.

        - `type: "high"`

      - `BetaManagedAgentsEffortXHigh object`

        Extra-high effort. Not all models accept this level.

        - `type: "xhigh"`

      - `BetaManagedAgentsEffortMax object`

        Maximum effort. Favors reasoning depth over latency.

        - `type: "max"`

    - `inference_geo: optional string or null`

      Geographic region for model inference. When unset, requests fall through to the workspace's default_inference_geo. On update, `model` is whole-object replacement — omitting inference_geo clears it.

    - `speed: optional "standard" or "fast" or null`

      Inference speed mode. `fast` provides significantly faster output token generation at premium pricing. Defaults to `standard`. Not all models support `fast`; invalid combinations are rejected at create time.

      - `"standard"`

      - `"fast"`

- `name: string`

  Human-readable name for the agent.

  minLength: 1, maxLength: 256

- `description: optional string or null`

  Description of what the agent does.

  maxLength: 2048

- `execution_identity: optional BetaManagedAgentsExecutionIdentityParams or null`

  Execution principal for runs of this agent. Omitting it, sending null, or sending `{"type": "service_account"}` stores the default.

  - `BetaManagedAgentsAWSRoleExecutionIdentityParams object`

    An AWS IAM role principal.

    - `type: "aws_role"`

    - `role_arn: string`

      The IAM role's ARN, e.g. "arn:aws:iam::123456789012:role/my-agent-runner". Maximum 2048 characters.

      maxLength: 2048, pattern: ^arn:aws(-[a-z]+)*:iam::[0-9]{12}:role/[\w+=,.@/-]+$

  - `BetaManagedAgentsServiceAccountExecutionIdentityParams object`

    The Anthropic-managed service account — the default execution principal. Carries no identifier.

    - `type: "service_account"`

- `mcp_servers: optional array of BetaManagedAgentsURLMCPServerParams`

  MCP servers this agent connects to. Maximum 20. Names must be unique within the array. Every server must be referenced by an `mcp_toolset` in `tools`; unreferenced servers are rejected. See the [MCP connector guide](https://platform.claude.com/docs/en/managed-agents/mcp-connector?sdk=http).

  - `type: "url"`

  - `name: string`

    Unique name for this server, referenced by mcp_toolset configurations. 1-255 characters.

    minLength: 1, maxLength: 255

  - `url: string`

    Endpoint URL for the MCP server.

    maxLength: 2048

- `metadata: optional map[string]`

  Arbitrary key-value metadata. Maximum 16 pairs, keys up to 64 chars, values up to 512 chars.

- `multiagent: optional BetaManagedAgentsMultiagentParams or null`

  Multiagent orchestration configuration.

  - `BetaManagedAgentsMultiagentCoordinatorParams object`

    Recommendation: use `multiagent_20261001` instead of `coordinator`. A coordinator topology: the session's primary thread orchestrates work by spawning session threads, each running an agent drawn from the `agents` roster.

    - `type: "coordinator"`

    - `agents: array of BetaManagedAgentsMultiagentRosterEntryParams`

      Agents the coordinator may spawn as session threads. 1–20 entries. Each entry is an agent ID string, a versioned `{"type":"agent","id","version"}` reference, or `{"type":"self"}` to allow recursive self-invocation. Entries must reference distinct agents (after resolving `self` and string forms); at most one `self`. Referenced agents must exist, must not be archived, and must not themselves have `multiagent` set (depth limit 1).

      - `string`

      - `BetaManagedAgentsAgentParams object`

        Specification for an Agent. Provide a specific `version` or use the short-form `agent="agent_id"` for the most recent version

        - `type: "agent"`

        - `id: string`

          The `agent` ID.

          minLength: 1, maxLength: 128

        - `version: optional number`

          The specific `agent` version to use. Omit to use the latest version. Must be at least 1 if specified.

          format: int32

      - `BetaManagedAgentsMultiagentSelfParams object`

        Sentinel roster entry meaning "the agent that owns this configuration". Resolved server-side to a concrete agent reference.

        - `type: "self"`

      - `BetaManagedAgentsAdvisorParams object`

        Platform advisor roster entry: a model the session's primary thread may consult mid-turn. At most one per roster; the entry occupies the roster name `anthropic.advisor`.

        - `type: "advisor"`

        - `model: string`

          A Claude model id. The model must be permitted as an advisor for this agent's model.

          minLength: 1, maxLength: 256

  - `BetaManagedAgentsMultiagent20261001Params object`

    Multiagent configuration with three members, each enabled or disabled on its own. On an update, if the agent's stored `multiagent` also has type `multiagent_20261001`, this configuration is merged into the stored one, level by level, instead of replacing it. A key that the update omits keeps its stored value. A key sent as null takes its default, on create as well, so `"workflows": null` enables workflows. An object sent with a `type` other than the stored one replaces the stored object, and the keys that it omits take their defaults. A `predefined_agents` list that is sent replaces the stored list. Every object that is sent needs its `type`, and an enabled `advisor` needs its `model`. Other validation applies to the merged result.

    - `type: "multiagent_20261001"`

    - `advisor: optional BetaManagedAgentsMultiagentAdvisorParams or null`

      Whether the session's primary thread can consult an advisor model. Defaults to disabled.

      - `BetaManagedAgentsMultiagentAdvisorEnabledParams object`

        The session's primary thread can consult `model` mid-turn.

        - `type: "enabled"`

        - `model: string`

          A Claude model id. The model must be permitted as an advisor for this agent's model.

          minLength: 1, maxLength: 256

      - `BetaManagedAgentsMultiagentAdvisorDisabledParams object`

        The agent has no advisor.

        - `type: "disabled"`

    - `subagents: optional BetaManagedAgentsMultiagentSubagentsParams or null`

      Whether the agent can spawn session threads. Defaults to enabled.

      - `BetaManagedAgentsMultiagentSubagentsEnabledParams object`

        The agent can spawn session threads. Each thread runs a predefined agent, which is a saved agent in `predefined_agents`, or an inline agent, which the agent defines when it spawns the thread and which is not saved. If `inline_agents` is disabled, `predefined_agents` must name at least one agent.

        - `type: "enabled"`

        - `inline_agents: optional BetaManagedAgentsMultiagentInlineAgentsParams or null`

          Whether the agent can define inline agents when it spawns session threads. Defaults to enabled.

          - `BetaManagedAgentsMultiagentInlineAgentsEnabledParams object`

            The agent can define inline agents.

            - `type: "enabled"`

          - `BetaManagedAgentsMultiagentInlineAgentsDisabledParams object`

            The agent cannot define inline agents.

            - `type: "disabled"`

        - `predefined_agents: optional array of BetaManagedAgentsMultiagentPredefinedAgentParams or null`

          Predefined agents that this agent can spawn as session threads. At most 20. Defaults to null. Null and an empty list both mean no predefined agents. This list is separate from `workflows.predefined_agents`, and an agent in one list is not added to the other.

          - `string`

          - `BetaManagedAgentsAgentParams object`

            Specification for an Agent. Provide a specific `version` or use the short-form `agent="agent_id"` for the most recent version

          - `BetaManagedAgentsMultiagentSelfParams object`

            Sentinel roster entry meaning "the agent that owns this configuration". Resolved server-side to a concrete agent reference.

      - `BetaManagedAgentsMultiagentSubagentsDisabledParams object`

        The agent cannot spawn session threads.

        - `type: "disabled"`

    - `workflows: optional BetaManagedAgentsMultiagentWorkflowsParams or null`

      Whether the agent can start workflow runs. Defaults to enabled.

      - `BetaManagedAgentsMultiagentWorkflowsEnabledParams object`

        The agent can start workflow runs. Each run follows a plan, a program that the agent writes. A plan can use predefined agents, which are the saved agents in `predefined_agents`, and inline agents, which it defines itself and which are not saved. If `inline_agents` is disabled, `predefined_agents` must name at least one agent.

        - `type: "enabled"`

        - `inline_agents: optional BetaManagedAgentsMultiagentInlineAgentsParams or null`

          Whether a run's plan can define inline agents. Defaults to enabled.

        - `predefined_agents: optional array of BetaManagedAgentsMultiagentPredefinedAgentParams or null`

          Predefined agents that a run's plan can use. At most 20. Defaults to null. Null and an empty list both mean no predefined agents. This list is separate from `subagents.predefined_agents`, and an agent in one list is not added to the other.

          - `string`

          - `BetaManagedAgentsAgentParams object`

            Specification for an Agent. Provide a specific `version` or use the short-form `agent="agent_id"` for the most recent version

          - `BetaManagedAgentsMultiagentSelfParams object`

            Sentinel roster entry meaning "the agent that owns this configuration". Resolved server-side to a concrete agent reference.

      - `BetaManagedAgentsMultiagentWorkflowsDisabledParams object`

        The agent cannot start workflow runs.

        - `type: "disabled"`

- `skills: optional array of BetaManagedAgentsSkillParams`

  Skills available to the agent.

  - `BetaManagedAgentsAnthropicSkillParams object`

    An Anthropic-managed skill.

    - `type: "anthropic"`

    - `skill_id: string`

      Identifier of the Anthropic skill (e.g., "xlsx").

      minLength: 1, maxLength: 64

    - `version: optional string or null`

      Version to pin. Defaults to latest if omitted.

      minLength: 1, maxLength: 64

  - `BetaManagedAgentsCustomSkillParams object`

    A user-created custom skill.

    - `type: "custom"`

    - `skill_id: string`

      Tagged ID of the custom skill (e.g., "skill_01XJ5...").

      minLength: 1, maxLength: 64

    - `version: optional string or null`

      Version to pin. Defaults to latest if omitted.

      minLength: 1, maxLength: 64

- `system: optional string or null`

  System prompt for the agent. Up to 400,000 bytes of UTF-8 text.

- `tools: optional array of BetaManagedAgentsAgentToolset20260401Params or BetaManagedAgentsMCPToolsetParams or BetaManagedAgentsCustomToolParams`

  Tool configurations available to the agent. Maximum of 256 tools across all toolsets allowed.

  - `BetaManagedAgentsAgentToolset20260401Params object`

    Configuration for built-in agent tools. Use this to enable or disable groups of tools available to the agent.

    - `type: "agent_toolset_20260401"`

    - `configs: optional array of BetaManagedAgentsAgentToolConfigParams`

      Per-tool configuration overrides.

      - `BetaManagedAgentsBashToolConfigParams object`

        Configuration override for the bash tool.

        - `type: optional "bash"`

        - `name: "bash"`

          Must be "bash".

        - `enabled: optional boolean or null`

          Whether this tool is enabled and available to Claude. Overrides the default_config setting.

        - `permission_policy: optional BetaManagedAgentsAlwaysAllowPolicy or BetaManagedAgentsAlwaysAskPolicy or BetaManagedAgentsAutoPolicy or null`

          Permission policy for this tool. Controls whether tool calls are auto-approved or require confirmation.

          - `BetaManagedAgentsAlwaysAllowPolicy object`

            Tool calls are automatically approved without user confirmation.

            - `type: "always_allow"`

          - `BetaManagedAgentsAlwaysAskPolicy object`

            Tool calls require user confirmation before execution.

            - `type: "always_ask"`

          - `BetaManagedAgentsAutoPolicy object`

            The server decides each tool call individually: it judges, from the tool, its input, and the session content so far, whether the call is safe to execute or high-risk, and evaluates it to allow when judged safe and to deny when judged high-risk. A call the server cannot reach a judgement on evaluates to ask, or for some causes to deny, for example when the organization is out of credits or has reached a spend limit.

            - `type: "auto"`

      - `BetaManagedAgentsEditToolConfigParams object`

        Configuration override for the edit tool.

        - `type: optional "edit"`

        - `name: "edit"`

          Must be "edit".

        - `enabled: optional boolean or null`

          Whether this tool is enabled and available to Claude. Overrides the default_config setting.

        - `permission_policy: optional BetaManagedAgentsAlwaysAllowPolicy or BetaManagedAgentsAlwaysAskPolicy or BetaManagedAgentsAutoPolicy or null`

          Permission policy for this tool. Controls whether tool calls are auto-approved or require confirmation.

          - `BetaManagedAgentsAlwaysAllowPolicy object`

            Tool calls are automatically approved without user confirmation.

          - `BetaManagedAgentsAlwaysAskPolicy object`

            Tool calls require user confirmation before execution.

          - `BetaManagedAgentsAutoPolicy object`

            The server decides each tool call individually: it judges, from the tool, its input, and the session content so far, whether the call is safe to execute or high-risk, and evaluates it to allow when judged safe and to deny when judged high-risk. A call the server cannot reach a judgement on evaluates to ask, or for some causes to deny, for example when the organization is out of credits or has reached a spend limit.

      - `BetaManagedAgentsReadToolConfigParams object`

        Configuration override for the read tool.

        - `type: optional "read"`

        - `name: "read"`

          Must be "read".

        - `enabled: optional boolean or null`

          Whether this tool is enabled and available to Claude. Overrides the default_config setting.

        - `permission_policy: optional BetaManagedAgentsAlwaysAllowPolicy or BetaManagedAgentsAlwaysAskPolicy or BetaManagedAgentsAutoPolicy or null`

          Permission policy for this tool. Controls whether tool calls are auto-approved or require confirmation.

          - `BetaManagedAgentsAlwaysAllowPolicy object`

            Tool calls are automatically approved without user confirmation.

          - `BetaManagedAgentsAlwaysAskPolicy object`

            Tool calls require user confirmation before execution.

          - `BetaManagedAgentsAutoPolicy object`

            The server decides each tool call individually: it judges, from the tool, its input, and the session content so far, whether the call is safe to execute or high-risk, and evaluates it to allow when judged safe and to deny when judged high-risk. A call the server cannot reach a judgement on evaluates to ask, or for some causes to deny, for example when the organization is out of credits or has reached a spend limit.

      - `BetaManagedAgentsWriteToolConfigParams object`

        Configuration override for the write tool.

        - `type: optional "write"`

        - `name: "write"`

          Must be "write".

        - `enabled: optional boolean or null`

          Whether this tool is enabled and available to Claude. Overrides the default_config setting.

        - `permission_policy: optional BetaManagedAgentsAlwaysAllowPolicy or BetaManagedAgentsAlwaysAskPolicy or BetaManagedAgentsAutoPolicy or null`

          Permission policy for this tool. Controls whether tool calls are auto-approved or require confirmation.

          - `BetaManagedAgentsAlwaysAllowPolicy object`

            Tool calls are automatically approved without user confirmation.

          - `BetaManagedAgentsAlwaysAskPolicy object`

            Tool calls require user confirmation before execution.

          - `BetaManagedAgentsAutoPolicy object`

            The server decides each tool call individually: it judges, from the tool, its input, and the session content so far, whether the call is safe to execute or high-risk, and evaluates it to allow when judged safe and to deny when judged high-risk. A call the server cannot reach a judgement on evaluates to ask, or for some causes to deny, for example when the organization is out of credits or has reached a spend limit.

      - `BetaManagedAgentsGlobToolConfigParams object`

        Configuration override for the glob tool.

        - `type: optional "glob"`

        - `name: "glob"`

          Must be "glob".

        - `enabled: optional boolean or null`

          Whether this tool is enabled and available to Claude. Overrides the default_config setting.

        - `permission_policy: optional BetaManagedAgentsAlwaysAllowPolicy or BetaManagedAgentsAlwaysAskPolicy or BetaManagedAgentsAutoPolicy or null`

          Permission policy for this tool. Controls whether tool calls are auto-approved or require confirmation.

          - `BetaManagedAgentsAlwaysAllowPolicy object`

            Tool calls are automatically approved without user confirmation.

          - `BetaManagedAgentsAlwaysAskPolicy object`

            Tool calls require user confirmation before execution.

          - `BetaManagedAgentsAutoPolicy object`

            The server decides each tool call individually: it judges, from the tool, its input, and the session content so far, whether the call is safe to execute or high-risk, and evaluates it to allow when judged safe and to deny when judged high-risk. A call the server cannot reach a judgement on evaluates to ask, or for some causes to deny, for example when the organization is out of credits or has reached a spend limit.

      - `BetaManagedAgentsGrepToolConfigParams object`

        Configuration override for the grep tool.

        - `type: optional "grep"`

        - `name: "grep"`

          Must be "grep".

        - `enabled: optional boolean or null`

          Whether this tool is enabled and available to Claude. Overrides the default_config setting.

        - `permission_policy: optional BetaManagedAgentsAlwaysAllowPolicy or BetaManagedAgentsAlwaysAskPolicy or BetaManagedAgentsAutoPolicy or null`

          Permission policy for this tool. Controls whether tool calls are auto-approved or require confirmation.

          - `BetaManagedAgentsAlwaysAllowPolicy object`

            Tool calls are automatically approved without user confirmation.

          - `BetaManagedAgentsAlwaysAskPolicy object`

            Tool calls require user confirmation before execution.

          - `BetaManagedAgentsAutoPolicy object`

            The server decides each tool call individually: it judges, from the tool, its input, and the session content so far, whether the call is safe to execute or high-risk, and evaluates it to allow when judged safe and to deny when judged high-risk. A call the server cannot reach a judgement on evaluates to ask, or for some causes to deny, for example when the organization is out of credits or has reached a spend limit.

      - `BetaManagedAgentsWebFetchToolConfigParams object`

        Configuration override for the web_fetch tool.

        - `type: optional "web_fetch"`

        - `name: "web_fetch"`

          Must be "web_fetch".

        - `allowed_domains: optional array of string`

          Only fetch URLs whose host is one of these domains or a subdomain of one. Each entry is a plain hostname like "docs.example.com" (no scheme, port, or path). At most 64 entries; an empty list is rejected (omit the field instead). Cannot be combined with blocked_domains.

        - `blocked_domains: optional array of string`

          Never fetch URLs whose host is one of these domains or a subdomain of one. Each entry is a plain hostname like "ads.example.com" (no scheme, port, or path). At most 64 entries; an empty list is rejected (omit the field instead). Cannot be combined with allowed_domains.

        - `enabled: optional boolean or null`

          Whether this tool is enabled and available to Claude. Overrides the default_config setting.

        - `max_content_tokens: optional number or null`

          Maximum number of tokens of fetched text content to include in context per call. Does not apply to binary content such as PDFs.

          format: int32

        - `permission_policy: optional BetaManagedAgentsAlwaysAllowPolicy or BetaManagedAgentsAlwaysAskPolicy or BetaManagedAgentsAutoPolicy or null`

          Permission policy for this tool. Controls whether tool calls are auto-approved or require confirmation.

          - `BetaManagedAgentsAlwaysAllowPolicy object`

            Tool calls are automatically approved without user confirmation.

          - `BetaManagedAgentsAlwaysAskPolicy object`

            Tool calls require user confirmation before execution.

          - `BetaManagedAgentsAutoPolicy object`

            The server decides each tool call individually: it judges, from the tool, its input, and the session content so far, whether the call is safe to execute or high-risk, and evaluates it to allow when judged safe and to deny when judged high-risk. A call the server cannot reach a judgement on evaluates to ask, or for some causes to deny, for example when the organization is out of credits or has reached a spend limit.

        - `url_sources: optional BetaManagedAgentsWebFetchURLSourcesParams or null`

          Which sources contribute URLs the tool may fetch. Omit to allow every source.

          - `client_tool_results: optional BetaManagedAgentsWebFetchURLSourceToolFilterParams or null`

            Which custom tools' results contribute URLs that may be fetched: "all" (the default), "none", or an only or except list. Each name in a list must be a custom tool in the same tools array.

            - `BetaManagedAgentsWebFetchURLSourceShorthand = "all" or "none"`

              String form of a url_sources value that has no field other than its type: "all" means {"type": "all"} and "none" means {"type": "none"}.

              - `"all"`

              - `"none"`

            - `BetaManagedAgentsWebFetchURLSourceToolFilter = BetaManagedAgentsWebFetchURLSourceAll or BetaManagedAgentsWebFetchURLSourceNone or BetaManagedAgentsWebFetchURLSourceOnly or BetaManagedAgentsWebFetchURLSourceExcept`

              Which tools' results contribute URLs that may be fetched.

              - `BetaManagedAgentsWebFetchURLSourceAll object`

                Every URL from this source may be fetched. This is the default.

                - `type: "all"`

              - `BetaManagedAgentsWebFetchURLSourceNone object`

                This source contributes no URLs that may be fetched.

                - `type: "none"`

              - `BetaManagedAgentsWebFetchURLSourceOnly object`

                Only the named tools' results contribute URLs that may be fetched.

                - `type: "only"`

                - `tools: array of BetaManagedAgentsWebFetchURLSourceToolReference`

                  The tools whose results contribute. Between 1 and 128 entries, each with a different name. An empty list is rejected; use "none" to allow no tool's results.

                  - `type: "tool_reference"`

                    Must be "tool_reference".

                  - `name: string`

                    Name of the tool. Compared exactly, so upper and lower case letters are different.

                    minLength: 1, maxLength: 128

              - `BetaManagedAgentsWebFetchURLSourceExcept object`

                Every tool's results contribute URLs that may be fetched, except the named tools' results.

                - `type: "except"`

                - `tools: array of BetaManagedAgentsWebFetchURLSourceToolReference`

                  The tools whose results do not contribute. Between 1 and 128 entries, each with a different name. An empty list is rejected; use "all" to leave out no tool's results.

                  - `type: "tool_reference"`

                    Must be "tool_reference".

                  - `name: string`

                    Name of the tool. Compared exactly, so upper and lower case letters are different.

                    minLength: 1, maxLength: 128

          - `server_tool_results: optional BetaManagedAgentsWebFetchURLSourceToolFilterParams or null`

            Which of the web_search and web_fetch tools' results contribute URLs that may be fetched: "all" (the default), "none", or an only or except list. Each name in a list must be "web_search" or "web_fetch".

          - `user_input: optional BetaManagedAgentsWebFetchURLSourceUserInputParams or null`

            Whether URLs in the text of user messages may be fetched: "all" (the default) or "none".

            - `BetaManagedAgentsWebFetchURLSourceShorthand = "all" or "none"`

              String form of a url_sources value that has no field other than its type: "all" means {"type": "all"} and "none" means {"type": "none"}.

            - `BetaManagedAgentsWebFetchURLSourceUserInput = BetaManagedAgentsWebFetchURLSourceAll or BetaManagedAgentsWebFetchURLSourceNone`

              Whether URLs in the text of user messages may be fetched.

              - `BetaManagedAgentsWebFetchURLSourceAll object`

                Every URL from this source may be fetched. This is the default.

              - `BetaManagedAgentsWebFetchURLSourceNone object`

                This source contributes no URLs that may be fetched.

      - `BetaManagedAgentsWebSearchToolConfigParams object`

        Configuration override for the web_search tool.

        - `type: optional "web_search"`

        - `name: "web_search"`

          Must be "web_search".

        - `allowed_domains: optional array of string`

          Only return search results whose host is one of these domains or a subdomain of one. Each entry is a plain hostname like "docs.example.com" (no scheme or port; an optional path suffix is accepted). At most 64 entries; an empty list is rejected (omit the field instead). Cannot be combined with blocked_domains.

        - `blocked_domains: optional array of string`

          Never return search results whose host is one of these domains or a subdomain of one. Each entry is a plain hostname like "ads.example.com" (no scheme or port; an optional path suffix is accepted). At most 64 entries; an empty list is rejected (omit the field instead). Cannot be combined with allowed_domains.

        - `enabled: optional boolean or null`

          Whether this tool is enabled and available to Claude. Overrides the default_config setting.

        - `permission_policy: optional BetaManagedAgentsAlwaysAllowPolicy or BetaManagedAgentsAlwaysAskPolicy or BetaManagedAgentsAutoPolicy or null`

          Permission policy for this tool. Controls whether tool calls are auto-approved or require confirmation.

          - `BetaManagedAgentsAlwaysAllowPolicy object`

            Tool calls are automatically approved without user confirmation.

          - `BetaManagedAgentsAlwaysAskPolicy object`

            Tool calls require user confirmation before execution.

          - `BetaManagedAgentsAutoPolicy object`

            The server decides each tool call individually: it judges, from the tool, its input, and the session content so far, whether the call is safe to execute or high-risk, and evaluates it to allow when judged safe and to deny when judged high-risk. A call the server cannot reach a judgement on evaluates to ask, or for some causes to deny, for example when the organization is out of credits or has reached a spend limit.

        - `user_location: optional BetaManagedAgentsUserLocation or null`

          Approximate user location for search result localization.

          - `type: "approximate"`

            Location precision. Only "approximate" is supported.

          - `city: optional string or null`

            City name.

            minLength: 1, maxLength: 255

          - `country: optional string or null`

            Two-letter ISO 3166-1 country code, uppercase.

            pattern: ^[A-Z]{2}$

          - `region: optional string or null`

            Region or state name.

            minLength: 1, maxLength: 255

          - `timezone: optional string or null`

            IANA timezone identifier, e.g. "America/Los_Angeles".

            minLength: 1, maxLength: 255

    - `default_config: optional BetaManagedAgentsAgentToolsetDefaultConfigParams or null`

      Default configuration applied to all tools in this set.

      - `enabled: optional boolean or null`

        Whether tools are enabled and available to Claude by default. Defaults to true if not specified.

      - `permission_policy: optional BetaManagedAgentsAlwaysAllowPolicy or BetaManagedAgentsAlwaysAskPolicy or BetaManagedAgentsAutoPolicy or null`

        Default permission policy for tools. Controls whether tool calls are auto-approved or require confirmation.

        - `BetaManagedAgentsAlwaysAllowPolicy object`

          Tool calls are automatically approved without user confirmation.

        - `BetaManagedAgentsAlwaysAskPolicy object`

          Tool calls require user confirmation before execution.

        - `BetaManagedAgentsAutoPolicy object`

          The server decides each tool call individually: it judges, from the tool, its input, and the session content so far, whether the call is safe to execute or high-risk, and evaluates it to allow when judged safe and to deny when judged high-risk. A call the server cannot reach a judgement on evaluates to ask, or for some causes to deny, for example when the organization is out of credits or has reached a spend limit.

  - `BetaManagedAgentsMCPToolsetParams object`

    Configuration for tools from an MCP server defined in `mcp_servers`.

    - `type: "mcp_toolset"`

    - `mcp_server_name: string`

      Name of the MCP server. Must match a server name from the mcp_servers array. 1-255 characters.

      minLength: 1, maxLength: 255

    - `configs: optional array of BetaManagedAgentsMCPToolConfigParams`

      Per-tool configuration overrides.

      - `name: string`

        Name of the MCP tool to configure. 1-128 characters.

        minLength: 1, maxLength: 128

      - `enabled: optional boolean or null`

        Whether this tool is enabled. Overrides the `default_config` setting.

      - `permission_policy: optional BetaManagedAgentsAlwaysAllowPolicy or BetaManagedAgentsAlwaysAskPolicy or BetaManagedAgentsAutoPolicy or null`

        Permission policy for this tool. Overrides the `default_config` setting.

        - `BetaManagedAgentsAlwaysAllowPolicy object`

          Tool calls are automatically approved without user confirmation.

        - `BetaManagedAgentsAlwaysAskPolicy object`

          Tool calls require user confirmation before execution.

        - `BetaManagedAgentsAutoPolicy object`

          The server decides each tool call individually: it judges, from the tool, its input, and the session content so far, whether the call is safe to execute or high-risk, and evaluates it to allow when judged safe and to deny when judged high-risk. A call the server cannot reach a judgement on evaluates to ask, or for some causes to deny, for example when the organization is out of credits or has reached a spend limit.

    - `default_config: optional BetaManagedAgentsMCPToolsetDefaultConfigParams or null`

      Default configuration for all tools from this server.

      - `enabled: optional boolean or null`

        Whether tools are enabled by default. Defaults to true if not specified.

      - `permission_policy: optional BetaManagedAgentsAlwaysAllowPolicy or BetaManagedAgentsAlwaysAskPolicy or BetaManagedAgentsAutoPolicy or null`

        Default permission policy for tools from this server.

        - `BetaManagedAgentsAlwaysAllowPolicy object`

          Tool calls are automatically approved without user confirmation.

        - `BetaManagedAgentsAlwaysAskPolicy object`

          Tool calls require user confirmation before execution.

        - `BetaManagedAgentsAutoPolicy object`

          The server decides each tool call individually: it judges, from the tool, its input, and the session content so far, whether the call is safe to execute or high-risk, and evaluates it to allow when judged safe and to deny when judged high-risk. A call the server cannot reach a judgement on evaluates to ask, or for some causes to deny, for example when the organization is out of credits or has reached a spend limit.

  - `BetaManagedAgentsCustomToolParams object`

    A custom tool that the API client runs rather than the agent. Calls reach the client as `agent.custom_tool_use` events, and each event says what the client does next. The tool's `permission_policy` sets how the server decides each call: it allows the call (`always_allow`), asks for a `user.tool_confirmation` first (`always_ask`), or judges each call and can allow it, ask or refuse it (`auto`).

    - `type: "custom"`

    - `description: string`

      Description of what the tool does, shown to the agent to help it decide when to use the tool.

      minLength: 1

    - `input_schema: BetaManagedAgentsCustomToolInputSchema`

      JSON Schema defining the expected input parameters for the tool.

      - `type: "object"`

      - `properties: optional map[unknown] or null`

      - `required: optional array of string or null`

    - `name: string`

      Unique name for the tool. 1-128 characters; letters, digits, underscores, and hyphens.

      minLength: 1, maxLength: 128, pattern: ^[a-zA-Z0-9_-]{1,128}$

    - `permission_policy: optional BetaManagedAgentsAlwaysAllowPolicy or BetaManagedAgentsAlwaysAskPolicy or BetaManagedAgentsAutoPolicy or null`

      Permission policy for this tool, evaluated by the server for each call. The decision is in `evaluated_permission` on the call's `agent.custom_tool_use` event. On allow the client runs the tool and sends `user.custom_tool_result`. On ask the client first answers with `user.tool_confirmation` naming the event id and, if it allowed the call, runs the tool and sends `user.custom_tool_result` for the same id. On deny the client does not run the tool: the server closes the call with an error result itself, any result the client sends for that id has no effect, and the agent continues. Defaults to always_allow.

      - `BetaManagedAgentsAlwaysAllowPolicy object`

        Tool calls are automatically approved without user confirmation.

      - `BetaManagedAgentsAlwaysAskPolicy object`

        Tool calls require user confirmation before execution.

      - `BetaManagedAgentsAutoPolicy object`

        The server decides each tool call individually: it judges, from the tool, its input, and the session content so far, whether the call is safe to execute or high-risk, and evaluates it to allow when judged safe and to deny when judged high-risk. A call the server cannot reach a judgement on evaluates to ask, or for some causes to deny, for example when the organization is out of credits or has reached a spend limit.

### Returns

- `BetaManagedAgentsAgent object`

  A Managed Agents `agent`.

  - `type: "agent"`

  - `id: string`

  - `archived_at: string or null`

    When the agent was archived. Null if not archived.

    format: date-time

  - `created_at: string`

    A timestamp in RFC 3339 format

    format: date-time

  - `description: string or null`

  - `execution_identity: BetaManagedAgentsExecutionIdentity`

    Execution principal for runs of this agent. Always present; `{"type": "service_account"}` when runs carry no customer-named principal.

    - `BetaManagedAgentsAWSRoleExecutionIdentity object`

      An AWS IAM role principal as returned in API responses.

      - `type: "aws_role"`

      - `role_arn: string`

        The IAM role's ARN.

    - `BetaManagedAgentsServiceAccountExecutionIdentity object`

      The Anthropic-managed service account as returned in API responses.

      - `type: "service_account"`

  - `mcp_servers: array of BetaManagedAgentsMCPServerURLDefinition`

    - `type: "url"`

    - `name: string`

    - `url: string`

  - `metadata: map[string]`

  - `model: BetaManagedAgentsModelConfig`

    Model identifier and configuration.

    - `id: BetaManagedAgentsModel`

      The model that will power your agent.

      See [models](https://docs.anthropic.com/en/docs/models-overview) for additional details and options.

      - `"claude-opus-5-6"`

        Powerful intelligence for coding, knowledge work, and long-running agents

      - `"claude-sonnet-5-6"`

        Efficient model for coding and agents

      - `"claude-fable-5-2"`

        Built for the most ambitious work in coding, enterprise workflows, and the sciences

      - `"claude-haiku-5-5"`

        Fastest model for high-volume, real-time tasks

      - `"claude-sonnet-5-5"`

        Efficient model for coding and agents

      - `"claude-opus-5-5"`

        Powerful intelligence for coding, knowledge work, and long-running agents

      - `"claude-fable-5-1"`

        Frontier intelligence for ambitious tasks across coding, scientific discovery, and enterprise workflows

      - `"claude-sonnet-5"`

        Efficient model for coding and agents

      - `"claude-fable-5"`

        Next generation of intelligence for the hardest knowledge work and coding problems

      - `"claude-opus-5"`

        Powerful intelligence for long-running agents and coding

      - `"claude-opus-4-8"`

        Powerful intelligence for long-running agents and coding

      - `"claude-opus-4-7"`

        Powerful intelligence for long-running agents and coding

      - `"claude-opus-4-6"`

        Powerful intelligence for long-running agents and coding

      - `"claude-sonnet-4-6"`

        Best combination of speed and intelligence

      - `"claude-haiku-4-5"`

      - `"claude-haiku-4-5-20251001"`

      - `"claude-opus-4-5"`

        **Deprecated**: Will reach end-of-life on January 22, 2027. Please migrate to claude-opus-5-5. Visit https://docs.anthropic.com/en/docs/resources/model-deprecations for more information.

        Powerful intelligence for long-running agents and coding

      - `"claude-opus-4-5-20251101"`

        **Deprecated**: Will reach end-of-life on January 22, 2027. Please migrate to claude-opus-5-5. Visit https://docs.anthropic.com/en/docs/resources/model-deprecations for more information.

        Powerful intelligence for long-running agents and coding

      - `string`

    - `effort: optional BetaManagedAgentsEffortLow or BetaManagedAgentsEffortMedium or BetaManagedAgentsEffortHigh or 2 more`

      How hard Claude works on each inference call. One of `low`, `medium`, `high`, `xhigh`, `max`. Always present; resolved to the per-model default at save time when not supplied.

      - `BetaManagedAgentsEffortLow object`

        Low effort. Favors latency over reasoning depth.

        - `type: "low"`

      - `BetaManagedAgentsEffortMedium object`

        Medium effort. Balances latency and reasoning depth.

        - `type: "medium"`

      - `BetaManagedAgentsEffortHigh object`

        High effort. Favors reasoning depth.

        - `type: "high"`

      - `BetaManagedAgentsEffortXHigh object`

        Extra-high effort. Not all models accept this level.

        - `type: "xhigh"`

      - `BetaManagedAgentsEffortMax object`

        Maximum effort. Favors reasoning depth over latency.

        - `type: "max"`

    - `inference_geo: optional string`

      Geographic region for model inference. When unset, requests fall through to the workspace's default_inference_geo.

    - `speed: optional "standard" or "fast"`

      Inference speed mode. `fast` provides significantly faster output token generation at premium pricing. Defaults to `standard`. Not all models support `fast`; invalid combinations are rejected at create time.

      - `"standard"`

      - `"fast"`

  - `multiagent: BetaManagedAgentsMultiagent or null`

    Multiagent orchestration configuration. Null when the agent is single-threaded.

    - `BetaManagedAgentsMultiagentCoordinator object`

      Resolved coordinator topology with a concrete agent roster.

      - `type: "coordinator"`

      - `agents: array of BetaManagedAgentsAgentReference or BetaManagedAgentsAdvisor`

        Agents the coordinator may spawn as session threads, each resolved to a specific version.

        - `BetaManagedAgentsAgentReference object`

          A resolved agent reference with a concrete version.

          - `type: "agent"`

          - `id: string`

          - `version: number`

            format: int32

        - `BetaManagedAgentsAdvisor object`

          Platform advisor roster entry: a model the session's primary thread may consult mid-turn.

          - `type: "advisor"`

          - `model: string`

            The advisor model id.

    - `BetaManagedAgentsMultiagent20261001 object`

      Resolved multiagent configuration with three members, each enabled or disabled on its own.

      - `type: "multiagent_20261001"`

      - `advisor: BetaManagedAgentsMultiagentAdvisor`

        Whether the session's primary thread can consult an advisor model.

        - `BetaManagedAgentsMultiagentAdvisorEnabled object`

          The session's primary thread can consult `model` mid-turn.

          - `type: "enabled"`

          - `model: string`

            The advisor model id.

        - `BetaManagedAgentsMultiagentAdvisorDisabled object`

          The agent has no advisor.

          - `type: "disabled"`

      - `subagents: BetaManagedAgentsMultiagentSubagents`

        Whether the agent can spawn session threads.

        - `BetaManagedAgentsMultiagentSubagentsEnabled object`

          The agent can spawn session threads.

          - `type: "enabled"`

          - `inline_agents: BetaManagedAgentsMultiagentInlineAgents`

            Whether the agent can define inline agents, which are not saved, when it spawns session threads.

            - `BetaManagedAgentsMultiagentInlineAgentsEnabled object`

              The agent can define inline agents.

              - `type: "enabled"`

            - `BetaManagedAgentsMultiagentInlineAgentsDisabled object`

              The agent cannot define inline agents.

              - `type: "disabled"`

          - `predefined_agents: array of BetaManagedAgentsAgentReference`

            Predefined agents, which are saved agents that this agent can spawn as session threads, each resolved to a specific version.

            - `type: "agent"`

            - `id: string`

            - `version: number`

              format: int32

        - `BetaManagedAgentsMultiagentSubagentsDisabled object`

          The agent cannot spawn session threads.

          - `type: "disabled"`

      - `workflows: BetaManagedAgentsMultiagentWorkflows`

        Whether the agent can start workflow runs.

        - `BetaManagedAgentsMultiagentWorkflowsEnabled object`

          The agent can start workflow runs.

          - `type: "enabled"`

          - `inline_agents: BetaManagedAgentsMultiagentInlineAgents`

            Whether a run's plan can define inline agents, which are not saved.

          - `predefined_agents: array of BetaManagedAgentsAgentReference`

            Predefined agents, which are saved agents that a run's plan can use, each resolved to a specific version.

            - `type: "agent"`

            - `id: string`

            - `version: number`

              format: int32

        - `BetaManagedAgentsMultiagentWorkflowsDisabled object`

          The agent cannot start workflow runs.

          - `type: "disabled"`

  - `name: string`

  - `skills: array of BetaManagedAgentsAnthropicSkill or BetaManagedAgentsCustomSkill`

    - `BetaManagedAgentsAnthropicSkill object`

      A resolved Anthropic-managed skill.

      - `type: "anthropic"`

      - `skill_id: string`

      - `version: string`

    - `BetaManagedAgentsCustomSkill object`

      A resolved user-created custom skill.

      - `type: "custom"`

      - `skill_id: string`

      - `version: string`

  - `system: string or null`

  - `tools: array of BetaManagedAgentsAgentToolset20260401 or BetaManagedAgentsMCPToolset or BetaManagedAgentsCustomTool`

    - `BetaManagedAgentsAgentToolset20260401 object`

      - `type: "agent_toolset_20260401"`

      - `configs: array of BetaManagedAgentsAgentToolConfig`

        - `BetaManagedAgentsBashToolConfig object`

          Configuration for the bash tool.

          - `type: "bash"`

          - `enabled: boolean`

          - `name: "bash"`

          - `permission_policy: BetaManagedAgentsAlwaysAllowPolicy or BetaManagedAgentsAlwaysAskPolicy or BetaManagedAgentsAutoPolicy`

            Permission policy for tool execution.

            - `BetaManagedAgentsAlwaysAllowPolicy object`

              Tool calls are automatically approved without user confirmation.

              - `type: "always_allow"`

            - `BetaManagedAgentsAlwaysAskPolicy object`

              Tool calls require user confirmation before execution.

              - `type: "always_ask"`

            - `BetaManagedAgentsAutoPolicy object`

              The server decides each tool call individually: it judges, from the tool, its input, and the session content so far, whether the call is safe to execute or high-risk, and evaluates it to allow when judged safe and to deny when judged high-risk. A call the server cannot reach a judgement on evaluates to ask, or for some causes to deny, for example when the organization is out of credits or has reached a spend limit.

              - `type: "auto"`

        - `BetaManagedAgentsEditToolConfig object`

          Configuration for the edit tool.

          - `type: "edit"`

          - `enabled: boolean`

          - `name: "edit"`

          - `permission_policy: BetaManagedAgentsAlwaysAllowPolicy or BetaManagedAgentsAlwaysAskPolicy or BetaManagedAgentsAutoPolicy`

            Permission policy for tool execution.

            - `BetaManagedAgentsAlwaysAllowPolicy object`

              Tool calls are automatically approved without user confirmation.

            - `BetaManagedAgentsAlwaysAskPolicy object`

              Tool calls require user confirmation before execution.

            - `BetaManagedAgentsAutoPolicy object`

              The server decides each tool call individually: it judges, from the tool, its input, and the session content so far, whether the call is safe to execute or high-risk, and evaluates it to allow when judged safe and to deny when judged high-risk. A call the server cannot reach a judgement on evaluates to ask, or for some causes to deny, for example when the organization is out of credits or has reached a spend limit.

        - `BetaManagedAgentsReadToolConfig object`

          Configuration for the read tool.

          - `type: "read"`

          - `enabled: boolean`

          - `name: "read"`

          - `permission_policy: BetaManagedAgentsAlwaysAllowPolicy or BetaManagedAgentsAlwaysAskPolicy or BetaManagedAgentsAutoPolicy`

            Permission policy for tool execution.

            - `BetaManagedAgentsAlwaysAllowPolicy object`

              Tool calls are automatically approved without user confirmation.

            - `BetaManagedAgentsAlwaysAskPolicy object`

              Tool calls require user confirmation before execution.

            - `BetaManagedAgentsAutoPolicy object`

              The server decides each tool call individually: it judges, from the tool, its input, and the session content so far, whether the call is safe to execute or high-risk, and evaluates it to allow when judged safe and to deny when judged high-risk. A call the server cannot reach a judgement on evaluates to ask, or for some causes to deny, for example when the organization is out of credits or has reached a spend limit.

        - `BetaManagedAgentsWriteToolConfig object`

          Configuration for the write tool.

          - `type: "write"`

          - `enabled: boolean`

          - `name: "write"`

          - `permission_policy: BetaManagedAgentsAlwaysAllowPolicy or BetaManagedAgentsAlwaysAskPolicy or BetaManagedAgentsAutoPolicy`

            Permission policy for tool execution.

            - `BetaManagedAgentsAlwaysAllowPolicy object`

              Tool calls are automatically approved without user confirmation.

            - `BetaManagedAgentsAlwaysAskPolicy object`

              Tool calls require user confirmation before execution.

            - `BetaManagedAgentsAutoPolicy object`

              The server decides each tool call individually: it judges, from the tool, its input, and the session content so far, whether the call is safe to execute or high-risk, and evaluates it to allow when judged safe and to deny when judged high-risk. A call the server cannot reach a judgement on evaluates to ask, or for some causes to deny, for example when the organization is out of credits or has reached a spend limit.

        - `BetaManagedAgentsGlobToolConfig object`

          Configuration for the glob tool.

          - `type: "glob"`

          - `enabled: boolean`

          - `name: "glob"`

          - `permission_policy: BetaManagedAgentsAlwaysAllowPolicy or BetaManagedAgentsAlwaysAskPolicy or BetaManagedAgentsAutoPolicy`

            Permission policy for tool execution.

            - `BetaManagedAgentsAlwaysAllowPolicy object`

              Tool calls are automatically approved without user confirmation.

            - `BetaManagedAgentsAlwaysAskPolicy object`

              Tool calls require user confirmation before execution.

            - `BetaManagedAgentsAutoPolicy object`

              The server decides each tool call individually: it judges, from the tool, its input, and the session content so far, whether the call is safe to execute or high-risk, and evaluates it to allow when judged safe and to deny when judged high-risk. A call the server cannot reach a judgement on evaluates to ask, or for some causes to deny, for example when the organization is out of credits or has reached a spend limit.

        - `BetaManagedAgentsGrepToolConfig object`

          Configuration for the grep tool.

          - `type: "grep"`

          - `enabled: boolean`

          - `name: "grep"`

          - `permission_policy: BetaManagedAgentsAlwaysAllowPolicy or BetaManagedAgentsAlwaysAskPolicy or BetaManagedAgentsAutoPolicy`

            Permission policy for tool execution.

            - `BetaManagedAgentsAlwaysAllowPolicy object`

              Tool calls are automatically approved without user confirmation.

            - `BetaManagedAgentsAlwaysAskPolicy object`

              Tool calls require user confirmation before execution.

            - `BetaManagedAgentsAutoPolicy object`

              The server decides each tool call individually: it judges, from the tool, its input, and the session content so far, whether the call is safe to execute or high-risk, and evaluates it to allow when judged safe and to deny when judged high-risk. A call the server cannot reach a judgement on evaluates to ask, or for some causes to deny, for example when the organization is out of credits or has reached a spend limit.

        - `BetaManagedAgentsWebFetchToolConfig object`

          Configuration for the web_fetch tool.

          - `type: "web_fetch"`

          - `enabled: boolean`

          - `name: "web_fetch"`

          - `permission_policy: BetaManagedAgentsAlwaysAllowPolicy or BetaManagedAgentsAlwaysAskPolicy or BetaManagedAgentsAutoPolicy`

            Permission policy for tool execution.

            - `BetaManagedAgentsAlwaysAllowPolicy object`

              Tool calls are automatically approved without user confirmation.

            - `BetaManagedAgentsAlwaysAskPolicy object`

              Tool calls require user confirmation before execution.

            - `BetaManagedAgentsAutoPolicy object`

              The server decides each tool call individually: it judges, from the tool, its input, and the session content so far, whether the call is safe to execute or high-risk, and evaluates it to allow when judged safe and to deny when judged high-risk. A call the server cannot reach a judgement on evaluates to ask, or for some causes to deny, for example when the organization is out of credits or has reached a spend limit.

          - `url_sources: BetaManagedAgentsWebFetchURLSources or null`

            Which sources contribute URLs the tool may fetch, always in the object form. Null when not set, which allows every source.

            - `client_tool_results: BetaManagedAgentsWebFetchURLSourceToolFilter or null`

              Which custom tools' results contribute URLs that may be fetched. Null when not set, which allows every custom tool's results.

              - `BetaManagedAgentsWebFetchURLSourceAll object`

                Every URL from this source may be fetched. This is the default.

                - `type: "all"`

              - `BetaManagedAgentsWebFetchURLSourceNone object`

                This source contributes no URLs that may be fetched.

                - `type: "none"`

              - `BetaManagedAgentsWebFetchURLSourceOnly object`

                Only the named tools' results contribute URLs that may be fetched.

                - `type: "only"`

                - `tools: array of BetaManagedAgentsWebFetchURLSourceToolReference`

                  The tools whose results contribute. Between 1 and 128 entries, each with a different name. An empty list is rejected; use "none" to allow no tool's results.

                  - `type: "tool_reference"`

                    Must be "tool_reference".

                  - `name: string`

                    Name of the tool. Compared exactly, so upper and lower case letters are different.

                    minLength: 1, maxLength: 128

              - `BetaManagedAgentsWebFetchURLSourceExcept object`

                Every tool's results contribute URLs that may be fetched, except the named tools' results.

                - `type: "except"`

                - `tools: array of BetaManagedAgentsWebFetchURLSourceToolReference`

                  The tools whose results do not contribute. Between 1 and 128 entries, each with a different name. An empty list is rejected; use "all" to leave out no tool's results.

                  - `type: "tool_reference"`

                    Must be "tool_reference".

                  - `name: string`

                    Name of the tool. Compared exactly, so upper and lower case letters are different.

                    minLength: 1, maxLength: 128

            - `server_tool_results: BetaManagedAgentsWebFetchURLSourceToolFilter or null`

              Which of the web_search and web_fetch tools' results contribute URLs that may be fetched. Null when not set, which allows both.

            - `user_input: BetaManagedAgentsWebFetchURLSourceUserInput or null`

              Whether URLs in the text of user messages may be fetched. Null when not set, which allows them.

              - `BetaManagedAgentsWebFetchURLSourceAll object`

                Every URL from this source may be fetched. This is the default.

              - `BetaManagedAgentsWebFetchURLSourceNone object`

                This source contributes no URLs that may be fetched.

          - `allowed_domains: optional array of string`

          - `blocked_domains: optional array of string`

          - `max_content_tokens: optional number or null`

            format: int32

        - `BetaManagedAgentsWebSearchToolConfig object`

          Configuration for the web_search tool.

          - `type: "web_search"`

          - `enabled: boolean`

          - `name: "web_search"`

          - `permission_policy: BetaManagedAgentsAlwaysAllowPolicy or BetaManagedAgentsAlwaysAskPolicy or BetaManagedAgentsAutoPolicy`

            Permission policy for tool execution.

            - `BetaManagedAgentsAlwaysAllowPolicy object`

              Tool calls are automatically approved without user confirmation.

            - `BetaManagedAgentsAlwaysAskPolicy object`

              Tool calls require user confirmation before execution.

            - `BetaManagedAgentsAutoPolicy object`

              The server decides each tool call individually: it judges, from the tool, its input, and the session content so far, whether the call is safe to execute or high-risk, and evaluates it to allow when judged safe and to deny when judged high-risk. A call the server cannot reach a judgement on evaluates to ask, or for some causes to deny, for example when the organization is out of credits or has reached a spend limit.

          - `allowed_domains: optional array of string`

          - `blocked_domains: optional array of string`

          - `user_location: optional BetaManagedAgentsUserLocation or null`

            Approximate user location for search result localization.

            - `type: "approximate"`

              Location precision. Only "approximate" is supported.

            - `city: optional string or null`

              City name.

              minLength: 1, maxLength: 255

            - `country: optional string or null`

              Two-letter ISO 3166-1 country code, uppercase.

              pattern: ^[A-Z]{2}$

            - `region: optional string or null`

              Region or state name.

              minLength: 1, maxLength: 255

            - `timezone: optional string or null`

              IANA timezone identifier, e.g. "America/Los_Angeles".

              minLength: 1, maxLength: 255

      - `default_config: BetaManagedAgentsAgentToolsetDefaultConfig`

        Resolved default configuration for agent tools.

        - `enabled: boolean`

        - `permission_policy: BetaManagedAgentsAlwaysAllowPolicy or BetaManagedAgentsAlwaysAskPolicy or BetaManagedAgentsAutoPolicy`

          Permission policy for tool execution.

          - `BetaManagedAgentsAlwaysAllowPolicy object`

            Tool calls are automatically approved without user confirmation.

          - `BetaManagedAgentsAlwaysAskPolicy object`

            Tool calls require user confirmation before execution.

          - `BetaManagedAgentsAutoPolicy object`

            The server decides each tool call individually: it judges, from the tool, its input, and the session content so far, whether the call is safe to execute or high-risk, and evaluates it to allow when judged safe and to deny when judged high-risk. A call the server cannot reach a judgement on evaluates to ask, or for some causes to deny, for example when the organization is out of credits or has reached a spend limit.

    - `BetaManagedAgentsMCPToolset object`

      - `type: "mcp_toolset"`

      - `configs: array of BetaManagedAgentsMCPToolConfig`

        - `enabled: boolean`

        - `name: string`

        - `permission_policy: BetaManagedAgentsAlwaysAllowPolicy or BetaManagedAgentsAlwaysAskPolicy or BetaManagedAgentsAutoPolicy`

          Permission policy for tool execution.

          - `BetaManagedAgentsAlwaysAllowPolicy object`

            Tool calls are automatically approved without user confirmation.

          - `BetaManagedAgentsAlwaysAskPolicy object`

            Tool calls require user confirmation before execution.

          - `BetaManagedAgentsAutoPolicy object`

            The server decides each tool call individually: it judges, from the tool, its input, and the session content so far, whether the call is safe to execute or high-risk, and evaluates it to allow when judged safe and to deny when judged high-risk. A call the server cannot reach a judgement on evaluates to ask, or for some causes to deny, for example when the organization is out of credits or has reached a spend limit.

      - `default_config: BetaManagedAgentsMCPToolsetDefaultConfig`

        Resolved default configuration for all tools from an MCP server.

        - `enabled: boolean`

        - `permission_policy: BetaManagedAgentsAlwaysAllowPolicy or BetaManagedAgentsAlwaysAskPolicy or BetaManagedAgentsAutoPolicy`

          Permission policy for tool execution.

          - `BetaManagedAgentsAlwaysAllowPolicy object`

            Tool calls are automatically approved without user confirmation.

          - `BetaManagedAgentsAlwaysAskPolicy object`

            Tool calls require user confirmation before execution.

          - `BetaManagedAgentsAutoPolicy object`

            The server decides each tool call individually: it judges, from the tool, its input, and the session content so far, whether the call is safe to execute or high-risk, and evaluates it to allow when judged safe and to deny when judged high-risk. A call the server cannot reach a judgement on evaluates to ask, or for some causes to deny, for example when the organization is out of credits or has reached a spend limit.

      - `mcp_server_name: string`

    - `BetaManagedAgentsCustomTool object`

      A custom tool as returned in API responses.

      - `type: "custom"`

      - `description: string`

      - `input_schema: BetaManagedAgentsCustomToolInputSchema`

        JSON Schema for custom tool input parameters.

        - `type: "object"`

        - `properties: optional map[unknown] or null`

        - `required: optional array of string or null`

      - `name: string`

      - `permission_policy: optional BetaManagedAgentsAlwaysAllowPolicy or BetaManagedAgentsAlwaysAskPolicy or BetaManagedAgentsAutoPolicy`

        Permission policy for this tool. Can be absent when none was set, which means always_allow.

        - `BetaManagedAgentsAlwaysAllowPolicy object`

          Tool calls are automatically approved without user confirmation.

        - `BetaManagedAgentsAlwaysAskPolicy object`

          Tool calls require user confirmation before execution.

        - `BetaManagedAgentsAutoPolicy object`

          The server decides each tool call individually: it judges, from the tool, its input, and the session content so far, whether the call is safe to execute or high-risk, and evaluates it to allow when judged safe and to deny when judged high-risk. A call the server cannot reach a judgement on evaluates to ask, or for some causes to deny, for example when the organization is out of credits or has reached a spend limit.

  - `updated_at: string`

    A timestamp in RFC 3339 format

    format: date-time

  - `version: number`

    The agent's current version. Starts at 1 and increments when the agent is modified.

    format: int32

### Example

```bash
curl https://api.anthropic.com/v1/agents \
    -H 'Content-Type: application/json' \
    -H 'anthropic-version: 2026-10-21' \
    -H 'anthropic-beta: managed-agents-2026-04-01' \
    -H "Authorization: Bearer $ANTHROPIC_API_KEY" \
    -d '{
          "model": {
            "id": "claude-opus-5-5",
            "effort": "high",
            "speed": "standard"
          },
          "name": "My First Agent",
          "description": "A general-purpose starter agent.",
          "metadata": {
            "foo": "bar"
          },
          "multiagent": {
            "type": "multiagent_20261001",
            "workflows": {
              "type": "enabled"
            }
          },
          "system": "You are a general-purpose agent that can research, write code, run commands, and use connected tools to complete the user'\''s task end to end.",
          "tools": [
            {
              "type": "agent_toolset_20260401"
            }
          ]
        }'
```

#### Response (200)

```json
{
  "id": "agent_011CZkYpogX7uDKUyvBTophP",
  "archived_at": null,
  "created_at": "2026-03-15T10:00:00Z",
  "description": "A general-purpose starter agent.",
  "execution_identity": {
    "type": "service_account"
  },
  "mcp_servers": [
    {
      "name": "example-mcp",
      "type": "url",
      "url": "https://example-server.modelcontextprotocol.io/sse"
    }
  ],
  "metadata": {
    "foo": "bar"
  },
  "model": {
    "id": "claude-opus-5-5",
    "effort": {
      "type": "low"
    },
    "inference_geo": "inference_geo",
    "speed": "standard"
  },
  "multiagent": null,
  "name": "My First Agent",
  "skills": [
    {
      "skill_id": "xlsx",
      "type": "anthropic",
      "version": "1"
    },
    {
      "skill_id": "skill_011CZkZFNu9hAbo3jZPRgTmx",
      "type": "custom",
      "version": "2"
    }
  ],
  "system": "You are a general-purpose agent that can research, write code, run commands, and use connected tools to complete the user's task end to end.",
  "tools": [
    {
      "configs": [],
      "default_config": {
        "enabled": true,
        "permission_policy": {
          "type": "always_ask"
        }
      },
      "type": "agent_toolset_20260401"
    }
  ],
  "type": "agent",
  "updated_at": "2026-03-15T10:00:00Z",
  "version": 1
}
```

### Example (Claude Platform on AWS)

```bash
curl https://aws-external-anthropic.$AWS_REGION.api.aws/v1/agents \
    -H 'Content-Type: application/json' \
    -H 'anthropic-version: 2026-10-21' \
    -H 'anthropic-beta: managed-agents-2026-04-01' \
    --aws-sigv4 "aws:amz:$AWS_REGION:aws-external-anthropic" \
    --user "$AWS_ACCESS_KEY_ID:$AWS_SECRET_ACCESS_KEY" \
    -H "x-amz-security-token: $AWS_SESSION_TOKEN" \
    -H "anthropic-workspace-id: $ANTHROPIC_AWS_WORKSPACE_ID" \
    -d '{
          "model": {
            "id": "claude-opus-5-5",
            "effort": "high",
            "speed": "standard"
          },
          "name": "My First Agent",
          "description": "A general-purpose starter agent.",
          "metadata": {
            "foo": "bar"
          },
          "multiagent": {
            "type": "multiagent_20261001",
            "workflows": {
              "type": "enabled"
            }
          },
          "system": "You are a general-purpose agent that can research, write code, run commands, and use connected tools to complete the user'\''s task end to end.",
          "tools": [
            {
              "type": "agent_toolset_20260401"
            }
          ]
        }'
```

### Example (Google Cloud, Anthropic managed)

```bash
curl https://claude.googleapis.com/v1/projects/$ANTHROPIC_GOOGLE_CLOUD_PROJECT/locations/global/workspaces/$ANTHROPIC_GOOGLE_CLOUD_WORKSPACE_ID/invoke/v1/agents \
    -H 'Content-Type: application/json' \
    -H 'anthropic-version: 2026-10-21' \
    -H 'anthropic-beta: managed-agents-2026-04-01' \
    -H "Authorization: Bearer $(gcloud auth application-default print-access-token)" \
    -d '{
          "model": {
            "id": "claude-opus-5-5",
            "effort": "high",
            "speed": "standard"
          },
          "name": "My First Agent",
          "description": "A general-purpose starter agent.",
          "metadata": {
            "foo": "bar"
          },
          "multiagent": {
            "type": "multiagent_20261001",
            "workflows": {
              "type": "enabled"
            }
          },
          "system": "You are a general-purpose agent that can research, write code, run commands, and use connected tools to complete the user'\''s task end to end.",
          "tools": [
            {
              "type": "agent_toolset_20260401"
            }
          ]
        }'
```

## List Agents

**GET** `/v1/agents`

List Agents

### Query parameters

- `"created_at[gte]": optional string`

  Return agents created at or after this time (inclusive).

  format: date-time

- `"created_at[lte]": optional string`

  Return agents created at or before this time (inclusive).

  format: date-time

- `include_archived: optional boolean`

  Include archived agents in results. Defaults to false.

- `limit: optional number`

  Maximum results per page. Default 20, maximum 100.

  format: int32, maximum: 100

- `page: optional string`

  Opaque pagination cursor from a previous response.

### Headers

- `"anthropic-version": optional string`

  The version of the Claude API you want to use.

  Read more about versioning and our version history [here](https://platform.claude.com/docs/en/api/versioning?sdk=http).

- `"anthropic-beta": optional array of AnthropicBeta`

  This endpoint is in beta: requests must send `managed-agents-2026-04-01` in this header.

  - `string`

  - `"computer-use-2024-10-22"`

  - `"computer-use-2025-01-24"`

  - `"output-128k-2025-02-19"`

  - `"mcp-client-2025-04-04"`

  - `"mcp-client-2025-11-20"`

  - `"dev-full-thinking-2025-05-14"`

  - `"interleaved-thinking-2025-05-14"`

  - `"code-execution-2025-05-22"`

  - `"context-1m-2025-08-07"`

  - `"context-management-2025-06-27"`

  - `"model-context-window-exceeded-2025-08-26"`

  - `"fast-mode-2026-02-01"`

  - `"output-300k-2026-03-24"`

  - `"user-profiles-2026-03-24"`

  - `"user-profiles-2026-08-18"`

  - `"user-profiles-2026-09-04"`

  - `"advisor-tool-2026-03-01"`

  - `"managed-agents-2026-04-01"`

  - `"dreaming-2026-04-21"`

  - `"thinking-token-count-2026-05-13"`

  - `"server-side-fallback-2026-06-01"`

  - `"server-side-fallback-2026-07-01"`

  - `"fallback-credit-2026-06-01"`

  - `"fallback-credit-2026-07-01"`

  - `"agent-memory-2026-07-22"`

  - `"mid-conversation-tool-changes-2026-07-01"`

  - `"compact-2026-01-12"`

  - `"computer-use-2025-11-24"`

  - `"mcp-tunnels-2026-06-22"`

  - `"structured-outputs-2025-11-13"`

  - `"task-budgets-2026-03-13"`

  - `"thinking-display-updates-2026-08-18"`

  - `"mid-conversation-output-config-2026-07-01"`

  - `"thinking-binding-controls-2026-08-01"`

  - `"mid-conversation-system-clear-at-2026-08-21"`

  - `"compact-2026-09-04"`

  - `"inline-tools-2026-09-15"`

  - `"mcp-client-2026-09-15"`

  - `"ce-plugins-2026-09-01"`

  - `"spend-limit-reads-2026-09-26"`

  - `"telemetry-destinations-2026-08-11"`

  - `"webhooks-2026-10-07"`

  - `"admin-user-sign-out-2026-10-08"`

  - `"message-threads-2026-08-12"`

  - `"analytics-usage-cost-2026-08-24"`

  - `"experimental-claude-tag-2026-10-21"`

  - `"admin-ip-allowlist-2026-10-22"`

  - `"ce-claude-code-managed-settings-2026-10-06"`

  - `"ce-connectors-2026-09-16"`

  - `"ce-project-tags-2026-10-09"`

  - `"efs-2026-10-01"`

  - `"google-managed-data-controls-2026-09-01"`

  - `"mcp-client-2026-11-21"`

  - `"platform-efs-attestation-2026-11-05"`

  - `"resumption-2026-10-08"`

  - `"thinking-display-titles-2026-12-01"`

  - `"user-profiles-billing-2026-10-01"`

- `"anthropic-workspace-id": optional string`

  Optional header to select the Workspace for this request. The value is a Workspace ID (for example, `wrkspc_011CZkZaBF1tNoB5wlCeusgy`).

  Only needed for credentials that can act on more than one Workspace. A credential that belongs to a specific Workspace may omit it; if sent, it must match that Workspace.

### Returns

- `data: array of BetaManagedAgentsAgent`

  List of agents.

  - `type: "agent"`

  - `id: string`

  - `archived_at: string or null`

    When the agent was archived. Null if not archived.

    format: date-time

  - `created_at: string`

    A timestamp in RFC 3339 format

    format: date-time

  - `description: string or null`

  - `execution_identity: BetaManagedAgentsExecutionIdentity`

    Execution principal for runs of this agent. Always present; `{"type": "service_account"}` when runs carry no customer-named principal.

    - `BetaManagedAgentsAWSRoleExecutionIdentity object`

      An AWS IAM role principal as returned in API responses.

      - `type: "aws_role"`

      - `role_arn: string`

        The IAM role's ARN.

    - `BetaManagedAgentsServiceAccountExecutionIdentity object`

      The Anthropic-managed service account as returned in API responses.

      - `type: "service_account"`

  - `mcp_servers: array of BetaManagedAgentsMCPServerURLDefinition`

    - `type: "url"`

    - `name: string`

    - `url: string`

  - `metadata: map[string]`

  - `model: BetaManagedAgentsModelConfig`

    Model identifier and configuration.

    - `id: BetaManagedAgentsModel`

      The model that will power your agent.

      See [models](https://docs.anthropic.com/en/docs/models-overview) for additional details and options.

      - `"claude-opus-5-6"`

        Powerful intelligence for coding, knowledge work, and long-running agents

      - `"claude-sonnet-5-6"`

        Efficient model for coding and agents

      - `"claude-fable-5-2"`

        Built for the most ambitious work in coding, enterprise workflows, and the sciences

      - `"claude-haiku-5-5"`

        Fastest model for high-volume, real-time tasks

      - `"claude-sonnet-5-5"`

        Efficient model for coding and agents

      - `"claude-opus-5-5"`

        Powerful intelligence for coding, knowledge work, and long-running agents

      - `"claude-fable-5-1"`

        Frontier intelligence for ambitious tasks across coding, scientific discovery, and enterprise workflows

      - `"claude-sonnet-5"`

        Efficient model for coding and agents

      - `"claude-fable-5"`

        Next generation of intelligence for the hardest knowledge work and coding problems

      - `"claude-opus-5"`

        Powerful intelligence for long-running agents and coding

      - `"claude-opus-4-8"`

        Powerful intelligence for long-running agents and coding

      - `"claude-opus-4-7"`

        Powerful intelligence for long-running agents and coding

      - `"claude-opus-4-6"`

        Powerful intelligence for long-running agents and coding

      - `"claude-sonnet-4-6"`

        Best combination of speed and intelligence

      - `"claude-haiku-4-5"`

      - `"claude-haiku-4-5-20251001"`

      - `"claude-opus-4-5"`

        **Deprecated**: Will reach end-of-life on January 22, 2027. Please migrate to claude-opus-5-5. Visit https://docs.anthropic.com/en/docs/resources/model-deprecations for more information.

        Powerful intelligence for long-running agents and coding

      - `"claude-opus-4-5-20251101"`

        **Deprecated**: Will reach end-of-life on January 22, 2027. Please migrate to claude-opus-5-5. Visit https://docs.anthropic.com/en/docs/resources/model-deprecations for more information.

        Powerful intelligence for long-running agents and coding

      - `string`

    - `effort: optional BetaManagedAgentsEffortLow or BetaManagedAgentsEffortMedium or BetaManagedAgentsEffortHigh or 2 more`

      How hard Claude works on each inference call. One of `low`, `medium`, `high`, `xhigh`, `max`. Always present; resolved to the per-model default at save time when not supplied.

      - `BetaManagedAgentsEffortLow object`

        Low effort. Favors latency over reasoning depth.

        - `type: "low"`

      - `BetaManagedAgentsEffortMedium object`

        Medium effort. Balances latency and reasoning depth.

        - `type: "medium"`

      - `BetaManagedAgentsEffortHigh object`

        High effort. Favors reasoning depth.

        - `type: "high"`

      - `BetaManagedAgentsEffortXHigh object`

        Extra-high effort. Not all models accept this level.

        - `type: "xhigh"`

      - `BetaManagedAgentsEffortMax object`

        Maximum effort. Favors reasoning depth over latency.

        - `type: "max"`

    - `inference_geo: optional string`

      Geographic region for model inference. When unset, requests fall through to the workspace's default_inference_geo.

    - `speed: optional "standard" or "fast"`

      Inference speed mode. `fast` provides significantly faster output token generation at premium pricing. Defaults to `standard`. Not all models support `fast`; invalid combinations are rejected at create time.

      - `"standard"`

      - `"fast"`

  - `multiagent: BetaManagedAgentsMultiagent or null`

    Multiagent orchestration configuration. Null when the agent is single-threaded.

    - `BetaManagedAgentsMultiagentCoordinator object`

      Resolved coordinator topology with a concrete agent roster.

      - `type: "coordinator"`

      - `agents: array of BetaManagedAgentsAgentReference or BetaManagedAgentsAdvisor`

        Agents the coordinator may spawn as session threads, each resolved to a specific version.

        - `BetaManagedAgentsAgentReference object`

          A resolved agent reference with a concrete version.

          - `type: "agent"`

          - `id: string`

          - `version: number`

            format: int32

        - `BetaManagedAgentsAdvisor object`

          Platform advisor roster entry: a model the session's primary thread may consult mid-turn.

          - `type: "advisor"`

          - `model: string`

            The advisor model id.

    - `BetaManagedAgentsMultiagent20261001 object`

      Resolved multiagent configuration with three members, each enabled or disabled on its own.

      - `type: "multiagent_20261001"`

      - `advisor: BetaManagedAgentsMultiagentAdvisor`

        Whether the session's primary thread can consult an advisor model.

        - `BetaManagedAgentsMultiagentAdvisorEnabled object`

          The session's primary thread can consult `model` mid-turn.

          - `type: "enabled"`

          - `model: string`

            The advisor model id.

        - `BetaManagedAgentsMultiagentAdvisorDisabled object`

          The agent has no advisor.

          - `type: "disabled"`

      - `subagents: BetaManagedAgentsMultiagentSubagents`

        Whether the agent can spawn session threads.

        - `BetaManagedAgentsMultiagentSubagentsEnabled object`

          The agent can spawn session threads.

          - `type: "enabled"`

          - `inline_agents: BetaManagedAgentsMultiagentInlineAgents`

            Whether the agent can define inline agents, which are not saved, when it spawns session threads.

            - `BetaManagedAgentsMultiagentInlineAgentsEnabled object`

              The agent can define inline agents.

              - `type: "enabled"`

            - `BetaManagedAgentsMultiagentInlineAgentsDisabled object`

              The agent cannot define inline agents.

              - `type: "disabled"`

          - `predefined_agents: array of BetaManagedAgentsAgentReference`

            Predefined agents, which are saved agents that this agent can spawn as session threads, each resolved to a specific version.

            - `type: "agent"`

            - `id: string`

            - `version: number`

              format: int32

        - `BetaManagedAgentsMultiagentSubagentsDisabled object`

          The agent cannot spawn session threads.

          - `type: "disabled"`

      - `workflows: BetaManagedAgentsMultiagentWorkflows`

        Whether the agent can start workflow runs.

        - `BetaManagedAgentsMultiagentWorkflowsEnabled object`

          The agent can start workflow runs.

          - `type: "enabled"`

          - `inline_agents: BetaManagedAgentsMultiagentInlineAgents`

            Whether a run's plan can define inline agents, which are not saved.

          - `predefined_agents: array of BetaManagedAgentsAgentReference`

            Predefined agents, which are saved agents that a run's plan can use, each resolved to a specific version.

            - `type: "agent"`

            - `id: string`

            - `version: number`

              format: int32

        - `BetaManagedAgentsMultiagentWorkflowsDisabled object`

          The agent cannot start workflow runs.

          - `type: "disabled"`

  - `name: string`

  - `skills: array of BetaManagedAgentsAnthropicSkill or BetaManagedAgentsCustomSkill`

    - `BetaManagedAgentsAnthropicSkill object`

      A resolved Anthropic-managed skill.

      - `type: "anthropic"`

      - `skill_id: string`

      - `version: string`

    - `BetaManagedAgentsCustomSkill object`

      A resolved user-created custom skill.

      - `type: "custom"`

      - `skill_id: string`

      - `version: string`

  - `system: string or null`

  - `tools: array of BetaManagedAgentsAgentToolset20260401 or BetaManagedAgentsMCPToolset or BetaManagedAgentsCustomTool`

    - `BetaManagedAgentsAgentToolset20260401 object`

      - `type: "agent_toolset_20260401"`

      - `configs: array of BetaManagedAgentsAgentToolConfig`

        - `BetaManagedAgentsBashToolConfig object`

          Configuration for the bash tool.

          - `type: "bash"`

          - `enabled: boolean`

          - `name: "bash"`

          - `permission_policy: BetaManagedAgentsAlwaysAllowPolicy or BetaManagedAgentsAlwaysAskPolicy or BetaManagedAgentsAutoPolicy`

            Permission policy for tool execution.

            - `BetaManagedAgentsAlwaysAllowPolicy object`

              Tool calls are automatically approved without user confirmation.

              - `type: "always_allow"`

            - `BetaManagedAgentsAlwaysAskPolicy object`

              Tool calls require user confirmation before execution.

              - `type: "always_ask"`

            - `BetaManagedAgentsAutoPolicy object`

              The server decides each tool call individually: it judges, from the tool, its input, and the session content so far, whether the call is safe to execute or high-risk, and evaluates it to allow when judged safe and to deny when judged high-risk. A call the server cannot reach a judgement on evaluates to ask, or for some causes to deny, for example when the organization is out of credits or has reached a spend limit.

              - `type: "auto"`

        - `BetaManagedAgentsEditToolConfig object`

          Configuration for the edit tool.

          - `type: "edit"`

          - `enabled: boolean`

          - `name: "edit"`

          - `permission_policy: BetaManagedAgentsAlwaysAllowPolicy or BetaManagedAgentsAlwaysAskPolicy or BetaManagedAgentsAutoPolicy`

            Permission policy for tool execution.

            - `BetaManagedAgentsAlwaysAllowPolicy object`

              Tool calls are automatically approved without user confirmation.

            - `BetaManagedAgentsAlwaysAskPolicy object`

              Tool calls require user confirmation before execution.

            - `BetaManagedAgentsAutoPolicy object`

              The server decides each tool call individually: it judges, from the tool, its input, and the session content so far, whether the call is safe to execute or high-risk, and evaluates it to allow when judged safe and to deny when judged high-risk. A call the server cannot reach a judgement on evaluates to ask, or for some causes to deny, for example when the organization is out of credits or has reached a spend limit.

        - `BetaManagedAgentsReadToolConfig object`

          Configuration for the read tool.

          - `type: "read"`

          - `enabled: boolean`

          - `name: "read"`

          - `permission_policy: BetaManagedAgentsAlwaysAllowPolicy or BetaManagedAgentsAlwaysAskPolicy or BetaManagedAgentsAutoPolicy`

            Permission policy for tool execution.

            - `BetaManagedAgentsAlwaysAllowPolicy object`

              Tool calls are automatically approved without user confirmation.

            - `BetaManagedAgentsAlwaysAskPolicy object`

              Tool calls require user confirmation before execution.

            - `BetaManagedAgentsAutoPolicy object`

              The server decides each tool call individually: it judges, from the tool, its input, and the session content so far, whether the call is safe to execute or high-risk, and evaluates it to allow when judged safe and to deny when judged high-risk. A call the server cannot reach a judgement on evaluates to ask, or for some causes to deny, for example when the organization is out of credits or has reached a spend limit.

        - `BetaManagedAgentsWriteToolConfig object`

          Configuration for the write tool.

          - `type: "write"`

          - `enabled: boolean`

          - `name: "write"`

          - `permission_policy: BetaManagedAgentsAlwaysAllowPolicy or BetaManagedAgentsAlwaysAskPolicy or BetaManagedAgentsAutoPolicy`

            Permission policy for tool execution.

            - `BetaManagedAgentsAlwaysAllowPolicy object`

              Tool calls are automatically approved without user confirmation.

            - `BetaManagedAgentsAlwaysAskPolicy object`

              Tool calls require user confirmation before execution.

            - `BetaManagedAgentsAutoPolicy object`

              The server decides each tool call individually: it judges, from the tool, its input, and the session content so far, whether the call is safe to execute or high-risk, and evaluates it to allow when judged safe and to deny when judged high-risk. A call the server cannot reach a judgement on evaluates to ask, or for some causes to deny, for example when the organization is out of credits or has reached a spend limit.

        - `BetaManagedAgentsGlobToolConfig object`

          Configuration for the glob tool.

          - `type: "glob"`

          - `enabled: boolean`

          - `name: "glob"`

          - `permission_policy: BetaManagedAgentsAlwaysAllowPolicy or BetaManagedAgentsAlwaysAskPolicy or BetaManagedAgentsAutoPolicy`

            Permission policy for tool execution.

            - `BetaManagedAgentsAlwaysAllowPolicy object`

              Tool calls are automatically approved without user confirmation.

            - `BetaManagedAgentsAlwaysAskPolicy object`

              Tool calls require user confirmation before execution.

            - `BetaManagedAgentsAutoPolicy object`

              The server decides each tool call individually: it judges, from the tool, its input, and the session content so far, whether the call is safe to execute or high-risk, and evaluates it to allow when judged safe and to deny when judged high-risk. A call the server cannot reach a judgement on evaluates to ask, or for some causes to deny, for example when the organization is out of credits or has reached a spend limit.

        - `BetaManagedAgentsGrepToolConfig object`

          Configuration for the grep tool.

          - `type: "grep"`

          - `enabled: boolean`

          - `name: "grep"`

          - `permission_policy: BetaManagedAgentsAlwaysAllowPolicy or BetaManagedAgentsAlwaysAskPolicy or BetaManagedAgentsAutoPolicy`

            Permission policy for tool execution.

            - `BetaManagedAgentsAlwaysAllowPolicy object`

              Tool calls are automatically approved without user confirmation.

            - `BetaManagedAgentsAlwaysAskPolicy object`

              Tool calls require user confirmation before execution.

            - `BetaManagedAgentsAutoPolicy object`

              The server decides each tool call individually: it judges, from the tool, its input, and the session content so far, whether the call is safe to execute or high-risk, and evaluates it to allow when judged safe and to deny when judged high-risk. A call the server cannot reach a judgement on evaluates to ask, or for some causes to deny, for example when the organization is out of credits or has reached a spend limit.

        - `BetaManagedAgentsWebFetchToolConfig object`

          Configuration for the web_fetch tool.

          - `type: "web_fetch"`

          - `enabled: boolean`

          - `name: "web_fetch"`

          - `permission_policy: BetaManagedAgentsAlwaysAllowPolicy or BetaManagedAgentsAlwaysAskPolicy or BetaManagedAgentsAutoPolicy`

            Permission policy for tool execution.

            - `BetaManagedAgentsAlwaysAllowPolicy object`

              Tool calls are automatically approved without user confirmation.

            - `BetaManagedAgentsAlwaysAskPolicy object`

              Tool calls require user confirmation before execution.

            - `BetaManagedAgentsAutoPolicy object`

              The server decides each tool call individually: it judges, from the tool, its input, and the session content so far, whether the call is safe to execute or high-risk, and evaluates it to allow when judged safe and to deny when judged high-risk. A call the server cannot reach a judgement on evaluates to ask, or for some causes to deny, for example when the organization is out of credits or has reached a spend limit.

          - `url_sources: BetaManagedAgentsWebFetchURLSources or null`

            Which sources contribute URLs the tool may fetch, always in the object form. Null when not set, which allows every source.

            - `client_tool_results: BetaManagedAgentsWebFetchURLSourceToolFilter or null`

              Which custom tools' results contribute URLs that may be fetched. Null when not set, which allows every custom tool's results.

              - `BetaManagedAgentsWebFetchURLSourceAll object`

                Every URL from this source may be fetched. This is the default.

                - `type: "all"`

              - `BetaManagedAgentsWebFetchURLSourceNone object`

                This source contributes no URLs that may be fetched.

                - `type: "none"`

              - `BetaManagedAgentsWebFetchURLSourceOnly object`

                Only the named tools' results contribute URLs that may be fetched.

                - `type: "only"`

                - `tools: array of BetaManagedAgentsWebFetchURLSourceToolReference`

                  The tools whose results contribute. Between 1 and 128 entries, each with a different name. An empty list is rejected; use "none" to allow no tool's results.

                  - `type: "tool_reference"`

                    Must be "tool_reference".

                  - `name: string`

                    Name of the tool. Compared exactly, so upper and lower case letters are different.

                    minLength: 1, maxLength: 128

              - `BetaManagedAgentsWebFetchURLSourceExcept object`

                Every tool's results contribute URLs that may be fetched, except the named tools' results.

                - `type: "except"`

                - `tools: array of BetaManagedAgentsWebFetchURLSourceToolReference`

                  The tools whose results do not contribute. Between 1 and 128 entries, each with a different name. An empty list is rejected; use "all" to leave out no tool's results.

                  - `type: "tool_reference"`

                    Must be "tool_reference".

                  - `name: string`

                    Name of the tool. Compared exactly, so upper and lower case letters are different.

                    minLength: 1, maxLength: 128

            - `server_tool_results: BetaManagedAgentsWebFetchURLSourceToolFilter or null`

              Which of the web_search and web_fetch tools' results contribute URLs that may be fetched. Null when not set, which allows both.

            - `user_input: BetaManagedAgentsWebFetchURLSourceUserInput or null`

              Whether URLs in the text of user messages may be fetched. Null when not set, which allows them.

              - `BetaManagedAgentsWebFetchURLSourceAll object`

                Every URL from this source may be fetched. This is the default.

              - `BetaManagedAgentsWebFetchURLSourceNone object`

                This source contributes no URLs that may be fetched.

          - `allowed_domains: optional array of string`

          - `blocked_domains: optional array of string`

          - `max_content_tokens: optional number or null`

            format: int32

        - `BetaManagedAgentsWebSearchToolConfig object`

          Configuration for the web_search tool.

          - `type: "web_search"`

          - `enabled: boolean`

          - `name: "web_search"`

          - `permission_policy: BetaManagedAgentsAlwaysAllowPolicy or BetaManagedAgentsAlwaysAskPolicy or BetaManagedAgentsAutoPolicy`

            Permission policy for tool execution.

            - `BetaManagedAgentsAlwaysAllowPolicy object`

              Tool calls are automatically approved without user confirmation.

            - `BetaManagedAgentsAlwaysAskPolicy object`

              Tool calls require user confirmation before execution.

            - `BetaManagedAgentsAutoPolicy object`

              The server decides each tool call individually: it judges, from the tool, its input, and the session content so far, whether the call is safe to execute or high-risk, and evaluates it to allow when judged safe and to deny when judged high-risk. A call the server cannot reach a judgement on evaluates to ask, or for some causes to deny, for example when the organization is out of credits or has reached a spend limit.

          - `allowed_domains: optional array of string`

          - `blocked_domains: optional array of string`

          - `user_location: optional BetaManagedAgentsUserLocation or null`

            Approximate user location for search result localization.

            - `type: "approximate"`

              Location precision. Only "approximate" is supported.

            - `city: optional string or null`

              City name.

              minLength: 1, maxLength: 255

            - `country: optional string or null`

              Two-letter ISO 3166-1 country code, uppercase.

              pattern: ^[A-Z]{2}$

            - `region: optional string or null`

              Region or state name.

              minLength: 1, maxLength: 255

            - `timezone: optional string or null`

              IANA timezone identifier, e.g. "America/Los_Angeles".

              minLength: 1, maxLength: 255

      - `default_config: BetaManagedAgentsAgentToolsetDefaultConfig`

        Resolved default configuration for agent tools.

        - `enabled: boolean`

        - `permission_policy: BetaManagedAgentsAlwaysAllowPolicy or BetaManagedAgentsAlwaysAskPolicy or BetaManagedAgentsAutoPolicy`

          Permission policy for tool execution.

          - `BetaManagedAgentsAlwaysAllowPolicy object`

            Tool calls are automatically approved without user confirmation.

          - `BetaManagedAgentsAlwaysAskPolicy object`

            Tool calls require user confirmation before execution.

          - `BetaManagedAgentsAutoPolicy object`

            The server decides each tool call individually: it judges, from the tool, its input, and the session content so far, whether the call is safe to execute or high-risk, and evaluates it to allow when judged safe and to deny when judged high-risk. A call the server cannot reach a judgement on evaluates to ask, or for some causes to deny, for example when the organization is out of credits or has reached a spend limit.

    - `BetaManagedAgentsMCPToolset object`

      - `type: "mcp_toolset"`

      - `configs: array of BetaManagedAgentsMCPToolConfig`

        - `enabled: boolean`

        - `name: string`

        - `permission_policy: BetaManagedAgentsAlwaysAllowPolicy or BetaManagedAgentsAlwaysAskPolicy or BetaManagedAgentsAutoPolicy`

          Permission policy for tool execution.

          - `BetaManagedAgentsAlwaysAllowPolicy object`

            Tool calls are automatically approved without user confirmation.

          - `BetaManagedAgentsAlwaysAskPolicy object`

            Tool calls require user confirmation before execution.

          - `BetaManagedAgentsAutoPolicy object`

            The server decides each tool call individually: it judges, from the tool, its input, and the session content so far, whether the call is safe to execute or high-risk, and evaluates it to allow when judged safe and to deny when judged high-risk. A call the server cannot reach a judgement on evaluates to ask, or for some causes to deny, for example when the organization is out of credits or has reached a spend limit.

      - `default_config: BetaManagedAgentsMCPToolsetDefaultConfig`

        Resolved default configuration for all tools from an MCP server.

        - `enabled: boolean`

        - `permission_policy: BetaManagedAgentsAlwaysAllowPolicy or BetaManagedAgentsAlwaysAskPolicy or BetaManagedAgentsAutoPolicy`

          Permission policy for tool execution.

          - `BetaManagedAgentsAlwaysAllowPolicy object`

            Tool calls are automatically approved without user confirmation.

          - `BetaManagedAgentsAlwaysAskPolicy object`

            Tool calls require user confirmation before execution.

          - `BetaManagedAgentsAutoPolicy object`

            The server decides each tool call individually: it judges, from the tool, its input, and the session content so far, whether the call is safe to execute or high-risk, and evaluates it to allow when judged safe and to deny when judged high-risk. A call the server cannot reach a judgement on evaluates to ask, or for some causes to deny, for example when the organization is out of credits or has reached a spend limit.

      - `mcp_server_name: string`

    - `BetaManagedAgentsCustomTool object`

      A custom tool as returned in API responses.

      - `type: "custom"`

      - `description: string`

      - `input_schema: BetaManagedAgentsCustomToolInputSchema`

        JSON Schema for custom tool input parameters.

        - `type: "object"`

        - `properties: optional map[unknown] or null`

        - `required: optional array of string or null`

      - `name: string`

      - `permission_policy: optional BetaManagedAgentsAlwaysAllowPolicy or BetaManagedAgentsAlwaysAskPolicy or BetaManagedAgentsAutoPolicy`

        Permission policy for this tool. Can be absent when none was set, which means always_allow.

        - `BetaManagedAgentsAlwaysAllowPolicy object`

          Tool calls are automatically approved without user confirmation.

        - `BetaManagedAgentsAlwaysAskPolicy object`

          Tool calls require user confirmation before execution.

        - `BetaManagedAgentsAutoPolicy object`

          The server decides each tool call individually: it judges, from the tool, its input, and the session content so far, whether the call is safe to execute or high-risk, and evaluates it to allow when judged safe and to deny when judged high-risk. A call the server cannot reach a judgement on evaluates to ask, or for some causes to deny, for example when the organization is out of credits or has reached a spend limit.

  - `updated_at: string`

    A timestamp in RFC 3339 format

    format: date-time

  - `version: number`

    The agent's current version. Starts at 1 and increments when the agent is modified.

    format: int32

- `next_page: optional string or null`

  Opaque cursor for the next page. Null when no more results.

### Example

```bash
curl https://api.anthropic.com/v1/agents \
    -H 'anthropic-version: 2026-10-21' \
    -H 'anthropic-beta: managed-agents-2026-04-01' \
    -H "Authorization: Bearer $ANTHROPIC_API_KEY"
```

#### Response (200)

```json
{
  "data": [
    {
      "id": "agent_011CZkYpogX7uDKUyvBTophP",
      "archived_at": null,
      "created_at": "2026-03-15T10:00:00Z",
      "description": "A general-purpose starter agent.",
      "execution_identity": {
        "type": "service_account"
      },
      "mcp_servers": [
        {
          "name": "example-mcp",
          "type": "url",
          "url": "https://example-server.modelcontextprotocol.io/sse"
        }
      ],
      "metadata": {
        "foo": "bar"
      },
      "model": {
        "id": "claude-opus-5-5",
        "effort": {
          "type": "low"
        },
        "inference_geo": "inference_geo",
        "speed": "standard"
      },
      "multiagent": null,
      "name": "My First Agent",
      "skills": [
        {
          "skill_id": "xlsx",
          "type": "anthropic",
          "version": "1"
        },
        {
          "skill_id": "skill_011CZkZFNu9hAbo3jZPRgTmx",
          "type": "custom",
          "version": "2"
        }
      ],
      "system": "You are a general-purpose agent that can research, write code, run commands, and use connected tools to complete the user's task end to end.",
      "tools": [
        {
          "configs": [],
          "default_config": {
            "enabled": true,
            "permission_policy": {
              "type": "always_ask"
            }
          },
          "type": "agent_toolset_20260401"
        }
      ],
      "type": "agent",
      "updated_at": "2026-03-15T10:00:00Z",
      "version": 1
    }
  ],
  "next_page": "next_page"
}
```

### Example (Claude Platform on AWS)

```bash
curl https://aws-external-anthropic.$AWS_REGION.api.aws/v1/agents \
    -H 'anthropic-version: 2026-10-21' \
    -H 'anthropic-beta: managed-agents-2026-04-01' \
    --aws-sigv4 "aws:amz:$AWS_REGION:aws-external-anthropic" \
    --user "$AWS_ACCESS_KEY_ID:$AWS_SECRET_ACCESS_KEY" \
    -H "x-amz-security-token: $AWS_SESSION_TOKEN" \
    -H "anthropic-workspace-id: $ANTHROPIC_AWS_WORKSPACE_ID"
```

### Example (Google Cloud, Anthropic managed)

```bash
curl https://claude.googleapis.com/v1/projects/$ANTHROPIC_GOOGLE_CLOUD_PROJECT/locations/global/workspaces/$ANTHROPIC_GOOGLE_CLOUD_WORKSPACE_ID/invoke/v1/agents \
    -H 'anthropic-version: 2026-10-21' \
    -H 'anthropic-beta: managed-agents-2026-04-01' \
    -H "Authorization: Bearer $(gcloud auth application-default print-access-token)"
```

## Get Agent

**GET** `/v1/agents/{agent_id}`

Get Agent

### Path parameters

- `agent_id: string`

  Unique identifier of the agent to retrieve.

### Query parameters

- `version: optional number`

  Agent version. Omit for the most recent version. Must be at least 1 if specified.

  format: int32

### Headers

- `"anthropic-version": optional string`

  The version of the Claude API you want to use.

  Read more about versioning and our version history [here](https://platform.claude.com/docs/en/api/versioning?sdk=http).

- `"anthropic-beta": optional array of AnthropicBeta`

  This endpoint is in beta: requests must send `managed-agents-2026-04-01` in this header.

  - `string`

  - `"computer-use-2024-10-22"`

  - `"computer-use-2025-01-24"`

  - `"output-128k-2025-02-19"`

  - `"mcp-client-2025-04-04"`

  - `"mcp-client-2025-11-20"`

  - `"dev-full-thinking-2025-05-14"`

  - `"interleaved-thinking-2025-05-14"`

  - `"code-execution-2025-05-22"`

  - `"context-1m-2025-08-07"`

  - `"context-management-2025-06-27"`

  - `"model-context-window-exceeded-2025-08-26"`

  - `"fast-mode-2026-02-01"`

  - `"output-300k-2026-03-24"`

  - `"user-profiles-2026-03-24"`

  - `"user-profiles-2026-08-18"`

  - `"user-profiles-2026-09-04"`

  - `"advisor-tool-2026-03-01"`

  - `"managed-agents-2026-04-01"`

  - `"dreaming-2026-04-21"`

  - `"thinking-token-count-2026-05-13"`

  - `"server-side-fallback-2026-06-01"`

  - `"server-side-fallback-2026-07-01"`

  - `"fallback-credit-2026-06-01"`

  - `"fallback-credit-2026-07-01"`

  - `"agent-memory-2026-07-22"`

  - `"mid-conversation-tool-changes-2026-07-01"`

  - `"compact-2026-01-12"`

  - `"computer-use-2025-11-24"`

  - `"mcp-tunnels-2026-06-22"`

  - `"structured-outputs-2025-11-13"`

  - `"task-budgets-2026-03-13"`

  - `"thinking-display-updates-2026-08-18"`

  - `"mid-conversation-output-config-2026-07-01"`

  - `"thinking-binding-controls-2026-08-01"`

  - `"mid-conversation-system-clear-at-2026-08-21"`

  - `"compact-2026-09-04"`

  - `"inline-tools-2026-09-15"`

  - `"mcp-client-2026-09-15"`

  - `"ce-plugins-2026-09-01"`

  - `"spend-limit-reads-2026-09-26"`

  - `"telemetry-destinations-2026-08-11"`

  - `"webhooks-2026-10-07"`

  - `"admin-user-sign-out-2026-10-08"`

  - `"message-threads-2026-08-12"`

  - `"analytics-usage-cost-2026-08-24"`

  - `"experimental-claude-tag-2026-10-21"`

  - `"admin-ip-allowlist-2026-10-22"`

  - `"ce-claude-code-managed-settings-2026-10-06"`

  - `"ce-connectors-2026-09-16"`

  - `"ce-project-tags-2026-10-09"`

  - `"efs-2026-10-01"`

  - `"google-managed-data-controls-2026-09-01"`

  - `"mcp-client-2026-11-21"`

  - `"platform-efs-attestation-2026-11-05"`

  - `"resumption-2026-10-08"`

  - `"thinking-display-titles-2026-12-01"`

  - `"user-profiles-billing-2026-10-01"`

- `"anthropic-workspace-id": optional string`

  Optional header to select the Workspace for this request. The value is a Workspace ID (for example, `wrkspc_011CZkZaBF1tNoB5wlCeusgy`).

  Only needed for credentials that can act on more than one Workspace. A credential that belongs to a specific Workspace may omit it; if sent, it must match that Workspace.

### Returns

- `BetaManagedAgentsAgent object`

  A Managed Agents `agent`.

  - `type: "agent"`

  - `id: string`

  - `archived_at: string or null`

    When the agent was archived. Null if not archived.

    format: date-time

  - `created_at: string`

    A timestamp in RFC 3339 format

    format: date-time

  - `description: string or null`

  - `execution_identity: BetaManagedAgentsExecutionIdentity`

    Execution principal for runs of this agent. Always present; `{"type": "service_account"}` when runs carry no customer-named principal.

    - `BetaManagedAgentsAWSRoleExecutionIdentity object`

      An AWS IAM role principal as returned in API responses.

      - `type: "aws_role"`

      - `role_arn: string`

        The IAM role's ARN.

    - `BetaManagedAgentsServiceAccountExecutionIdentity object`

      The Anthropic-managed service account as returned in API responses.

      - `type: "service_account"`

  - `mcp_servers: array of BetaManagedAgentsMCPServerURLDefinition`

    - `type: "url"`

    - `name: string`

    - `url: string`

  - `metadata: map[string]`

  - `model: BetaManagedAgentsModelConfig`

    Model identifier and configuration.

    - `id: BetaManagedAgentsModel`

      The model that will power your agent.

      See [models](https://docs.anthropic.com/en/docs/models-overview) for additional details and options.

      - `"claude-opus-5-6"`

        Powerful intelligence for coding, knowledge work, and long-running agents

      - `"claude-sonnet-5-6"`

        Efficient model for coding and agents

      - `"claude-fable-5-2"`

        Built for the most ambitious work in coding, enterprise workflows, and the sciences

      - `"claude-haiku-5-5"`

        Fastest model for high-volume, real-time tasks

      - `"claude-sonnet-5-5"`

        Efficient model for coding and agents

      - `"claude-opus-5-5"`

        Powerful intelligence for coding, knowledge work, and long-running agents

      - `"claude-fable-5-1"`

        Frontier intelligence for ambitious tasks across coding, scientific discovery, and enterprise workflows

      - `"claude-sonnet-5"`

        Efficient model for coding and agents

      - `"claude-fable-5"`

        Next generation of intelligence for the hardest knowledge work and coding problems

      - `"claude-opus-5"`

        Powerful intelligence for long-running agents and coding

      - `"claude-opus-4-8"`

        Powerful intelligence for long-running agents and coding

      - `"claude-opus-4-7"`

        Powerful intelligence for long-running agents and coding

      - `"claude-opus-4-6"`

        Powerful intelligence for long-running agents and coding

      - `"claude-sonnet-4-6"`

        Best combination of speed and intelligence

      - `"claude-haiku-4-5"`

      - `"claude-haiku-4-5-20251001"`

      - `"claude-opus-4-5"`

        **Deprecated**: Will reach end-of-life on January 22, 2027. Please migrate to claude-opus-5-5. Visit https://docs.anthropic.com/en/docs/resources/model-deprecations for more information.

        Powerful intelligence for long-running agents and coding

      - `"claude-opus-4-5-20251101"`

        **Deprecated**: Will reach end-of-life on January 22, 2027. Please migrate to claude-opus-5-5. Visit https://docs.anthropic.com/en/docs/resources/model-deprecations for more information.

        Powerful intelligence for long-running agents and coding

      - `string`

    - `effort: optional BetaManagedAgentsEffortLow or BetaManagedAgentsEffortMedium or BetaManagedAgentsEffortHigh or 2 more`

      How hard Claude works on each inference call. One of `low`, `medium`, `high`, `xhigh`, `max`. Always present; resolved to the per-model default at save time when not supplied.

      - `BetaManagedAgentsEffortLow object`

        Low effort. Favors latency over reasoning depth.

        - `type: "low"`

      - `BetaManagedAgentsEffortMedium object`

        Medium effort. Balances latency and reasoning depth.

        - `type: "medium"`

      - `BetaManagedAgentsEffortHigh object`

        High effort. Favors reasoning depth.

        - `type: "high"`

      - `BetaManagedAgentsEffortXHigh object`

        Extra-high effort. Not all models accept this level.

        - `type: "xhigh"`

      - `BetaManagedAgentsEffortMax object`

        Maximum effort. Favors reasoning depth over latency.

        - `type: "max"`

    - `inference_geo: optional string`

      Geographic region for model inference. When unset, requests fall through to the workspace's default_inference_geo.

    - `speed: optional "standard" or "fast"`

      Inference speed mode. `fast` provides significantly faster output token generation at premium pricing. Defaults to `standard`. Not all models support `fast`; invalid combinations are rejected at create time.

      - `"standard"`

      - `"fast"`

  - `multiagent: BetaManagedAgentsMultiagent or null`

    Multiagent orchestration configuration. Null when the agent is single-threaded.

    - `BetaManagedAgentsMultiagentCoordinator object`

      Resolved coordinator topology with a concrete agent roster.

      - `type: "coordinator"`

      - `agents: array of BetaManagedAgentsAgentReference or BetaManagedAgentsAdvisor`

        Agents the coordinator may spawn as session threads, each resolved to a specific version.

        - `BetaManagedAgentsAgentReference object`

          A resolved agent reference with a concrete version.

          - `type: "agent"`

          - `id: string`

          - `version: number`

            format: int32

        - `BetaManagedAgentsAdvisor object`

          Platform advisor roster entry: a model the session's primary thread may consult mid-turn.

          - `type: "advisor"`

          - `model: string`

            The advisor model id.

    - `BetaManagedAgentsMultiagent20261001 object`

      Resolved multiagent configuration with three members, each enabled or disabled on its own.

      - `type: "multiagent_20261001"`

      - `advisor: BetaManagedAgentsMultiagentAdvisor`

        Whether the session's primary thread can consult an advisor model.

        - `BetaManagedAgentsMultiagentAdvisorEnabled object`

          The session's primary thread can consult `model` mid-turn.

          - `type: "enabled"`

          - `model: string`

            The advisor model id.

        - `BetaManagedAgentsMultiagentAdvisorDisabled object`

          The agent has no advisor.

          - `type: "disabled"`

      - `subagents: BetaManagedAgentsMultiagentSubagents`

        Whether the agent can spawn session threads.

        - `BetaManagedAgentsMultiagentSubagentsEnabled object`

          The agent can spawn session threads.

          - `type: "enabled"`

          - `inline_agents: BetaManagedAgentsMultiagentInlineAgents`

            Whether the agent can define inline agents, which are not saved, when it spawns session threads.

            - `BetaManagedAgentsMultiagentInlineAgentsEnabled object`

              The agent can define inline agents.

              - `type: "enabled"`

            - `BetaManagedAgentsMultiagentInlineAgentsDisabled object`

              The agent cannot define inline agents.

              - `type: "disabled"`

          - `predefined_agents: array of BetaManagedAgentsAgentReference`

            Predefined agents, which are saved agents that this agent can spawn as session threads, each resolved to a specific version.

            - `type: "agent"`

            - `id: string`

            - `version: number`

              format: int32

        - `BetaManagedAgentsMultiagentSubagentsDisabled object`

          The agent cannot spawn session threads.

          - `type: "disabled"`

      - `workflows: BetaManagedAgentsMultiagentWorkflows`

        Whether the agent can start workflow runs.

        - `BetaManagedAgentsMultiagentWorkflowsEnabled object`

          The agent can start workflow runs.

          - `type: "enabled"`

          - `inline_agents: BetaManagedAgentsMultiagentInlineAgents`

            Whether a run's plan can define inline agents, which are not saved.

          - `predefined_agents: array of BetaManagedAgentsAgentReference`

            Predefined agents, which are saved agents that a run's plan can use, each resolved to a specific version.

            - `type: "agent"`

            - `id: string`

            - `version: number`

              format: int32

        - `BetaManagedAgentsMultiagentWorkflowsDisabled object`

          The agent cannot start workflow runs.

          - `type: "disabled"`

  - `name: string`

  - `skills: array of BetaManagedAgentsAnthropicSkill or BetaManagedAgentsCustomSkill`

    - `BetaManagedAgentsAnthropicSkill object`

      A resolved Anthropic-managed skill.

      - `type: "anthropic"`

      - `skill_id: string`

      - `version: string`

    - `BetaManagedAgentsCustomSkill object`

      A resolved user-created custom skill.

      - `type: "custom"`

      - `skill_id: string`

      - `version: string`

  - `system: string or null`

  - `tools: array of BetaManagedAgentsAgentToolset20260401 or BetaManagedAgentsMCPToolset or BetaManagedAgentsCustomTool`

    - `BetaManagedAgentsAgentToolset20260401 object`

      - `type: "agent_toolset_20260401"`

      - `configs: array of BetaManagedAgentsAgentToolConfig`

        - `BetaManagedAgentsBashToolConfig object`

          Configuration for the bash tool.

          - `type: "bash"`

          - `enabled: boolean`

          - `name: "bash"`

          - `permission_policy: BetaManagedAgentsAlwaysAllowPolicy or BetaManagedAgentsAlwaysAskPolicy or BetaManagedAgentsAutoPolicy`

            Permission policy for tool execution.

            - `BetaManagedAgentsAlwaysAllowPolicy object`

              Tool calls are automatically approved without user confirmation.

              - `type: "always_allow"`

            - `BetaManagedAgentsAlwaysAskPolicy object`

              Tool calls require user confirmation before execution.

              - `type: "always_ask"`

            - `BetaManagedAgentsAutoPolicy object`

              The server decides each tool call individually: it judges, from the tool, its input, and the session content so far, whether the call is safe to execute or high-risk, and evaluates it to allow when judged safe and to deny when judged high-risk. A call the server cannot reach a judgement on evaluates to ask, or for some causes to deny, for example when the organization is out of credits or has reached a spend limit.

              - `type: "auto"`

        - `BetaManagedAgentsEditToolConfig object`

          Configuration for the edit tool.

          - `type: "edit"`

          - `enabled: boolean`

          - `name: "edit"`

          - `permission_policy: BetaManagedAgentsAlwaysAllowPolicy or BetaManagedAgentsAlwaysAskPolicy or BetaManagedAgentsAutoPolicy`

            Permission policy for tool execution.

            - `BetaManagedAgentsAlwaysAllowPolicy object`

              Tool calls are automatically approved without user confirmation.

            - `BetaManagedAgentsAlwaysAskPolicy object`

              Tool calls require user confirmation before execution.

            - `BetaManagedAgentsAutoPolicy object`

              The server decides each tool call individually: it judges, from the tool, its input, and the session content so far, whether the call is safe to execute or high-risk, and evaluates it to allow when judged safe and to deny when judged high-risk. A call the server cannot reach a judgement on evaluates to ask, or for some causes to deny, for example when the organization is out of credits or has reached a spend limit.

        - `BetaManagedAgentsReadToolConfig object`

          Configuration for the read tool.

          - `type: "read"`

          - `enabled: boolean`

          - `name: "read"`

          - `permission_policy: BetaManagedAgentsAlwaysAllowPolicy or BetaManagedAgentsAlwaysAskPolicy or BetaManagedAgentsAutoPolicy`

            Permission policy for tool execution.

            - `BetaManagedAgentsAlwaysAllowPolicy object`

              Tool calls are automatically approved without user confirmation.

            - `BetaManagedAgentsAlwaysAskPolicy object`

              Tool calls require user confirmation before execution.

            - `BetaManagedAgentsAutoPolicy object`

              The server decides each tool call individually: it judges, from the tool, its input, and the session content so far, whether the call is safe to execute or high-risk, and evaluates it to allow when judged safe and to deny when judged high-risk. A call the server cannot reach a judgement on evaluates to ask, or for some causes to deny, for example when the organization is out of credits or has reached a spend limit.

        - `BetaManagedAgentsWriteToolConfig object`

          Configuration for the write tool.

          - `type: "write"`

          - `enabled: boolean`

          - `name: "write"`

          - `permission_policy: BetaManagedAgentsAlwaysAllowPolicy or BetaManagedAgentsAlwaysAskPolicy or BetaManagedAgentsAutoPolicy`

            Permission policy for tool execution.

            - `BetaManagedAgentsAlwaysAllowPolicy object`

              Tool calls are automatically approved without user confirmation.

            - `BetaManagedAgentsAlwaysAskPolicy object`

              Tool calls require user confirmation before execution.

            - `BetaManagedAgentsAutoPolicy object`

              The server decides each tool call individually: it judges, from the tool, its input, and the session content so far, whether the call is safe to execute or high-risk, and evaluates it to allow when judged safe and to deny when judged high-risk. A call the server cannot reach a judgement on evaluates to ask, or for some causes to deny, for example when the organization is out of credits or has reached a spend limit.

        - `BetaManagedAgentsGlobToolConfig object`

          Configuration for the glob tool.

          - `type: "glob"`

          - `enabled: boolean`

          - `name: "glob"`

          - `permission_policy: BetaManagedAgentsAlwaysAllowPolicy or BetaManagedAgentsAlwaysAskPolicy or BetaManagedAgentsAutoPolicy`

            Permission policy for tool execution.

            - `BetaManagedAgentsAlwaysAllowPolicy object`

              Tool calls are automatically approved without user confirmation.

            - `BetaManagedAgentsAlwaysAskPolicy object`

              Tool calls require user confirmation before execution.

            - `BetaManagedAgentsAutoPolicy object`

              The server decides each tool call individually: it judges, from the tool, its input, and the session content so far, whether the call is safe to execute or high-risk, and evaluates it to allow when judged safe and to deny when judged high-risk. A call the server cannot reach a judgement on evaluates to ask, or for some causes to deny, for example when the organization is out of credits or has reached a spend limit.

        - `BetaManagedAgentsGrepToolConfig object`

          Configuration for the grep tool.

          - `type: "grep"`

          - `enabled: boolean`

          - `name: "grep"`

          - `permission_policy: BetaManagedAgentsAlwaysAllowPolicy or BetaManagedAgentsAlwaysAskPolicy or BetaManagedAgentsAutoPolicy`

            Permission policy for tool execution.

            - `BetaManagedAgentsAlwaysAllowPolicy object`

              Tool calls are automatically approved without user confirmation.

            - `BetaManagedAgentsAlwaysAskPolicy object`

              Tool calls require user confirmation before execution.

            - `BetaManagedAgentsAutoPolicy object`

              The server decides each tool call individually: it judges, from the tool, its input, and the session content so far, whether the call is safe to execute or high-risk, and evaluates it to allow when judged safe and to deny when judged high-risk. A call the server cannot reach a judgement on evaluates to ask, or for some causes to deny, for example when the organization is out of credits or has reached a spend limit.

        - `BetaManagedAgentsWebFetchToolConfig object`

          Configuration for the web_fetch tool.

          - `type: "web_fetch"`

          - `enabled: boolean`

          - `name: "web_fetch"`

          - `permission_policy: BetaManagedAgentsAlwaysAllowPolicy or BetaManagedAgentsAlwaysAskPolicy or BetaManagedAgentsAutoPolicy`

            Permission policy for tool execution.

            - `BetaManagedAgentsAlwaysAllowPolicy object`

              Tool calls are automatically approved without user confirmation.

            - `BetaManagedAgentsAlwaysAskPolicy object`

              Tool calls require user confirmation before execution.

            - `BetaManagedAgentsAutoPolicy object`

              The server decides each tool call individually: it judges, from the tool, its input, and the session content so far, whether the call is safe to execute or high-risk, and evaluates it to allow when judged safe and to deny when judged high-risk. A call the server cannot reach a judgement on evaluates to ask, or for some causes to deny, for example when the organization is out of credits or has reached a spend limit.

          - `url_sources: BetaManagedAgentsWebFetchURLSources or null`

            Which sources contribute URLs the tool may fetch, always in the object form. Null when not set, which allows every source.

            - `client_tool_results: BetaManagedAgentsWebFetchURLSourceToolFilter or null`

              Which custom tools' results contribute URLs that may be fetched. Null when not set, which allows every custom tool's results.

              - `BetaManagedAgentsWebFetchURLSourceAll object`

                Every URL from this source may be fetched. This is the default.

                - `type: "all"`

              - `BetaManagedAgentsWebFetchURLSourceNone object`

                This source contributes no URLs that may be fetched.

                - `type: "none"`

              - `BetaManagedAgentsWebFetchURLSourceOnly object`

                Only the named tools' results contribute URLs that may be fetched.

                - `type: "only"`

                - `tools: array of BetaManagedAgentsWebFetchURLSourceToolReference`

                  The tools whose results contribute. Between 1 and 128 entries, each with a different name. An empty list is rejected; use "none" to allow no tool's results.

                  - `type: "tool_reference"`

                    Must be "tool_reference".

                  - `name: string`

                    Name of the tool. Compared exactly, so upper and lower case letters are different.

                    minLength: 1, maxLength: 128

              - `BetaManagedAgentsWebFetchURLSourceExcept object`

                Every tool's results contribute URLs that may be fetched, except the named tools' results.

                - `type: "except"`

                - `tools: array of BetaManagedAgentsWebFetchURLSourceToolReference`

                  The tools whose results do not contribute. Between 1 and 128 entries, each with a different name. An empty list is rejected; use "all" to leave out no tool's results.

                  - `type: "tool_reference"`

                    Must be "tool_reference".

                  - `name: string`

                    Name of the tool. Compared exactly, so upper and lower case letters are different.

                    minLength: 1, maxLength: 128

            - `server_tool_results: BetaManagedAgentsWebFetchURLSourceToolFilter or null`

              Which of the web_search and web_fetch tools' results contribute URLs that may be fetched. Null when not set, which allows both.

            - `user_input: BetaManagedAgentsWebFetchURLSourceUserInput or null`

              Whether URLs in the text of user messages may be fetched. Null when not set, which allows them.

              - `BetaManagedAgentsWebFetchURLSourceAll object`

                Every URL from this source may be fetched. This is the default.

              - `BetaManagedAgentsWebFetchURLSourceNone object`

                This source contributes no URLs that may be fetched.

          - `allowed_domains: optional array of string`

          - `blocked_domains: optional array of string`

          - `max_content_tokens: optional number or null`

            format: int32

        - `BetaManagedAgentsWebSearchToolConfig object`

          Configuration for the web_search tool.

          - `type: "web_search"`

          - `enabled: boolean`

          - `name: "web_search"`

          - `permission_policy: BetaManagedAgentsAlwaysAllowPolicy or BetaManagedAgentsAlwaysAskPolicy or BetaManagedAgentsAutoPolicy`

            Permission policy for tool execution.

            - `BetaManagedAgentsAlwaysAllowPolicy object`

              Tool calls are automatically approved without user confirmation.

            - `BetaManagedAgentsAlwaysAskPolicy object`

              Tool calls require user confirmation before execution.

            - `BetaManagedAgentsAutoPolicy object`

              The server decides each tool call individually: it judges, from the tool, its input, and the session content so far, whether the call is safe to execute or high-risk, and evaluates it to allow when judged safe and to deny when judged high-risk. A call the server cannot reach a judgement on evaluates to ask, or for some causes to deny, for example when the organization is out of credits or has reached a spend limit.

          - `allowed_domains: optional array of string`

          - `blocked_domains: optional array of string`

          - `user_location: optional BetaManagedAgentsUserLocation or null`

            Approximate user location for search result localization.

            - `type: "approximate"`

              Location precision. Only "approximate" is supported.

            - `city: optional string or null`

              City name.

              minLength: 1, maxLength: 255

            - `country: optional string or null`

              Two-letter ISO 3166-1 country code, uppercase.

              pattern: ^[A-Z]{2}$

            - `region: optional string or null`

              Region or state name.

              minLength: 1, maxLength: 255

            - `timezone: optional string or null`

              IANA timezone identifier, e.g. "America/Los_Angeles".

              minLength: 1, maxLength: 255

      - `default_config: BetaManagedAgentsAgentToolsetDefaultConfig`

        Resolved default configuration for agent tools.

        - `enabled: boolean`

        - `permission_policy: BetaManagedAgentsAlwaysAllowPolicy or BetaManagedAgentsAlwaysAskPolicy or BetaManagedAgentsAutoPolicy`

          Permission policy for tool execution.

          - `BetaManagedAgentsAlwaysAllowPolicy object`

            Tool calls are automatically approved without user confirmation.

          - `BetaManagedAgentsAlwaysAskPolicy object`

            Tool calls require user confirmation before execution.

          - `BetaManagedAgentsAutoPolicy object`

            The server decides each tool call individually: it judges, from the tool, its input, and the session content so far, whether the call is safe to execute or high-risk, and evaluates it to allow when judged safe and to deny when judged high-risk. A call the server cannot reach a judgement on evaluates to ask, or for some causes to deny, for example when the organization is out of credits or has reached a spend limit.

    - `BetaManagedAgentsMCPToolset object`

      - `type: "mcp_toolset"`

      - `configs: array of BetaManagedAgentsMCPToolConfig`

        - `enabled: boolean`

        - `name: string`

        - `permission_policy: BetaManagedAgentsAlwaysAllowPolicy or BetaManagedAgentsAlwaysAskPolicy or BetaManagedAgentsAutoPolicy`

          Permission policy for tool execution.

          - `BetaManagedAgentsAlwaysAllowPolicy object`

            Tool calls are automatically approved without user confirmation.

          - `BetaManagedAgentsAlwaysAskPolicy object`

            Tool calls require user confirmation before execution.

          - `BetaManagedAgentsAutoPolicy object`

            The server decides each tool call individually: it judges, from the tool, its input, and the session content so far, whether the call is safe to execute or high-risk, and evaluates it to allow when judged safe and to deny when judged high-risk. A call the server cannot reach a judgement on evaluates to ask, or for some causes to deny, for example when the organization is out of credits or has reached a spend limit.

      - `default_config: BetaManagedAgentsMCPToolsetDefaultConfig`

        Resolved default configuration for all tools from an MCP server.

        - `enabled: boolean`

        - `permission_policy: BetaManagedAgentsAlwaysAllowPolicy or BetaManagedAgentsAlwaysAskPolicy or BetaManagedAgentsAutoPolicy`

          Permission policy for tool execution.

          - `BetaManagedAgentsAlwaysAllowPolicy object`

            Tool calls are automatically approved without user confirmation.

          - `BetaManagedAgentsAlwaysAskPolicy object`

            Tool calls require user confirmation before execution.

          - `BetaManagedAgentsAutoPolicy object`

            The server decides each tool call individually: it judges, from the tool, its input, and the session content so far, whether the call is safe to execute or high-risk, and evaluates it to allow when judged safe and to deny when judged high-risk. A call the server cannot reach a judgement on evaluates to ask, or for some causes to deny, for example when the organization is out of credits or has reached a spend limit.

      - `mcp_server_name: string`

    - `BetaManagedAgentsCustomTool object`

      A custom tool as returned in API responses.

      - `type: "custom"`

      - `description: string`

      - `input_schema: BetaManagedAgentsCustomToolInputSchema`

        JSON Schema for custom tool input parameters.

        - `type: "object"`

        - `properties: optional map[unknown] or null`

        - `required: optional array of string or null`

      - `name: string`

      - `permission_policy: optional BetaManagedAgentsAlwaysAllowPolicy or BetaManagedAgentsAlwaysAskPolicy or BetaManagedAgentsAutoPolicy`

        Permission policy for this tool. Can be absent when none was set, which means always_allow.

        - `BetaManagedAgentsAlwaysAllowPolicy object`

          Tool calls are automatically approved without user confirmation.

        - `BetaManagedAgentsAlwaysAskPolicy object`

          Tool calls require user confirmation before execution.

        - `BetaManagedAgentsAutoPolicy object`

          The server decides each tool call individually: it judges, from the tool, its input, and the session content so far, whether the call is safe to execute or high-risk, and evaluates it to allow when judged safe and to deny when judged high-risk. A call the server cannot reach a judgement on evaluates to ask, or for some causes to deny, for example when the organization is out of credits or has reached a spend limit.

  - `updated_at: string`

    A timestamp in RFC 3339 format

    format: date-time

  - `version: number`

    The agent's current version. Starts at 1 and increments when the agent is modified.

    format: int32

### Example

```bash
curl https://api.anthropic.com/v1/agents/$AGENT_ID \
    -H 'anthropic-version: 2026-10-21' \
    -H 'anthropic-beta: managed-agents-2026-04-01' \
    -H "Authorization: Bearer $ANTHROPIC_API_KEY"
```

#### Response (200)

```json
{
  "id": "agent_011CZkYpogX7uDKUyvBTophP",
  "archived_at": null,
  "created_at": "2026-03-15T10:00:00Z",
  "description": "A general-purpose starter agent.",
  "execution_identity": {
    "type": "service_account"
  },
  "mcp_servers": [
    {
      "name": "example-mcp",
      "type": "url",
      "url": "https://example-server.modelcontextprotocol.io/sse"
    }
  ],
  "metadata": {
    "foo": "bar"
  },
  "model": {
    "id": "claude-opus-5-5",
    "effort": {
      "type": "low"
    },
    "inference_geo": "inference_geo",
    "speed": "standard"
  },
  "multiagent": null,
  "name": "My First Agent",
  "skills": [
    {
      "skill_id": "xlsx",
      "type": "anthropic",
      "version": "1"
    },
    {
      "skill_id": "skill_011CZkZFNu9hAbo3jZPRgTmx",
      "type": "custom",
      "version": "2"
    }
  ],
  "system": "You are a general-purpose agent that can research, write code, run commands, and use connected tools to complete the user's task end to end.",
  "tools": [
    {
      "configs": [],
      "default_config": {
        "enabled": true,
        "permission_policy": {
          "type": "always_ask"
        }
      },
      "type": "agent_toolset_20260401"
    }
  ],
  "type": "agent",
  "updated_at": "2026-03-15T10:00:00Z",
  "version": 1
}
```

### Example (Claude Platform on AWS)

```bash
curl https://aws-external-anthropic.$AWS_REGION.api.aws/v1/agents/$AGENT_ID \
    -H 'anthropic-version: 2026-10-21' \
    -H 'anthropic-beta: managed-agents-2026-04-01' \
    --aws-sigv4 "aws:amz:$AWS_REGION:aws-external-anthropic" \
    --user "$AWS_ACCESS_KEY_ID:$AWS_SECRET_ACCESS_KEY" \
    -H "x-amz-security-token: $AWS_SESSION_TOKEN" \
    -H "anthropic-workspace-id: $ANTHROPIC_AWS_WORKSPACE_ID"
```

### Example (Google Cloud, Anthropic managed)

```bash
curl https://claude.googleapis.com/v1/projects/$ANTHROPIC_GOOGLE_CLOUD_PROJECT/locations/global/workspaces/$ANTHROPIC_GOOGLE_CLOUD_WORKSPACE_ID/invoke/v1/agents/$AGENT_ID \
    -H 'anthropic-version: 2026-10-21' \
    -H 'anthropic-beta: managed-agents-2026-04-01' \
    -H "Authorization: Bearer $(gcloud auth application-default print-access-token)"
```

## Update Agent

**POST** `/v1/agents/{agent_id}`

Update Agent

### Path parameters

- `agent_id: string`

  Unique identifier of the agent to update.

### Headers

- `"anthropic-version": optional string`

  The version of the Claude API you want to use.

  Read more about versioning and our version history [here](https://platform.claude.com/docs/en/api/versioning?sdk=http).

- `"anthropic-beta": optional array of AnthropicBeta`

  This endpoint is in beta: requests must send `managed-agents-2026-04-01` in this header.

  - `string`

  - `"computer-use-2024-10-22"`

  - `"computer-use-2025-01-24"`

  - `"output-128k-2025-02-19"`

  - `"mcp-client-2025-04-04"`

  - `"mcp-client-2025-11-20"`

  - `"dev-full-thinking-2025-05-14"`

  - `"interleaved-thinking-2025-05-14"`

  - `"code-execution-2025-05-22"`

  - `"context-1m-2025-08-07"`

  - `"context-management-2025-06-27"`

  - `"model-context-window-exceeded-2025-08-26"`

  - `"fast-mode-2026-02-01"`

  - `"output-300k-2026-03-24"`

  - `"user-profiles-2026-03-24"`

  - `"user-profiles-2026-08-18"`

  - `"user-profiles-2026-09-04"`

  - `"advisor-tool-2026-03-01"`

  - `"managed-agents-2026-04-01"`

  - `"dreaming-2026-04-21"`

  - `"thinking-token-count-2026-05-13"`

  - `"server-side-fallback-2026-06-01"`

  - `"server-side-fallback-2026-07-01"`

  - `"fallback-credit-2026-06-01"`

  - `"fallback-credit-2026-07-01"`

  - `"agent-memory-2026-07-22"`

  - `"mid-conversation-tool-changes-2026-07-01"`

  - `"compact-2026-01-12"`

  - `"computer-use-2025-11-24"`

  - `"mcp-tunnels-2026-06-22"`

  - `"structured-outputs-2025-11-13"`

  - `"task-budgets-2026-03-13"`

  - `"thinking-display-updates-2026-08-18"`

  - `"mid-conversation-output-config-2026-07-01"`

  - `"thinking-binding-controls-2026-08-01"`

  - `"mid-conversation-system-clear-at-2026-08-21"`

  - `"compact-2026-09-04"`

  - `"inline-tools-2026-09-15"`

  - `"mcp-client-2026-09-15"`

  - `"ce-plugins-2026-09-01"`

  - `"spend-limit-reads-2026-09-26"`

  - `"telemetry-destinations-2026-08-11"`

  - `"webhooks-2026-10-07"`

  - `"admin-user-sign-out-2026-10-08"`

  - `"message-threads-2026-08-12"`

  - `"analytics-usage-cost-2026-08-24"`

  - `"experimental-claude-tag-2026-10-21"`

  - `"admin-ip-allowlist-2026-10-22"`

  - `"ce-claude-code-managed-settings-2026-10-06"`

  - `"ce-connectors-2026-09-16"`

  - `"ce-project-tags-2026-10-09"`

  - `"efs-2026-10-01"`

  - `"google-managed-data-controls-2026-09-01"`

  - `"mcp-client-2026-11-21"`

  - `"platform-efs-attestation-2026-11-05"`

  - `"resumption-2026-10-08"`

  - `"thinking-display-titles-2026-12-01"`

  - `"user-profiles-billing-2026-10-01"`

- `"anthropic-workspace-id": optional string`

  Optional header to select the Workspace for this request. The value is a Workspace ID (for example, `wrkspc_011CZkZaBF1tNoB5wlCeusgy`).

  Only needed for credentials that can act on more than one Workspace. A credential that belongs to a specific Workspace may omit it; if sent, it must match that Workspace.

### Body parameters

- `description: optional string or null`

  Description. Omit to preserve; send empty string or null to clear.

  maxLength: 2048

- `execution_identity: optional BetaManagedAgentsExecutionIdentityParams or null`

  Execution principal for runs of this agent. Full replacement. Omit to preserve; send null or `{"type": "service_account"}` to restore the default.

  - `BetaManagedAgentsAWSRoleExecutionIdentityParams object`

    An AWS IAM role principal.

    - `type: "aws_role"`

    - `role_arn: string`

      The IAM role's ARN, e.g. "arn:aws:iam::123456789012:role/my-agent-runner". Maximum 2048 characters.

      maxLength: 2048, pattern: ^arn:aws(-[a-z]+)*:iam::[0-9]{12}:role/[\w+=,.@/-]+$

  - `BetaManagedAgentsServiceAccountExecutionIdentityParams object`

    The Anthropic-managed service account — the default execution principal. Carries no identifier.

    - `type: "service_account"`

- `mcp_servers: optional array of BetaManagedAgentsURLMCPServerParams or null`

  MCP servers. Full replacement. Omit to preserve; send empty array or `null` to clear. Names must be unique. Maximum 20. Every server must be referenced by an `mcp_toolset` in the agent's resulting `tools`; unreferenced servers are rejected. See the [MCP connector guide](https://platform.claude.com/docs/en/managed-agents/mcp-connector?sdk=http).

  - `type: "url"`

  - `name: string`

    Unique name for this server, referenced by mcp_toolset configurations. 1-255 characters.

    minLength: 1, maxLength: 255

  - `url: string`

    Endpoint URL for the MCP server.

    maxLength: 2048

- `metadata: optional map[string] or null`

  Metadata patch. Set a key to a string to upsert it, or to null to delete it. Omit the field to preserve. The stored bag is limited to 16 keys (up to 64 chars each) with values up to 512 chars.

- `model: optional BetaManagedAgentsModel or BetaManagedAgentsModelConfigParams`

  Model identifier. Accepts the [model string](https://platform.claude.com/docs/en/about-claude/models/overview?sdk=http#latest-models-comparison), e.g. `claude-opus-5-5`, or a `model_config` object for additional configuration control. Omit to preserve. Cannot be cleared.

  - `BetaManagedAgentsModel = "claude-opus-5-6" or "claude-sonnet-5-6" or "claude-fable-5-2" or 15 more or string`

    The model that will power your agent.

    See [models](https://docs.anthropic.com/en/docs/models-overview) for additional details and options.

    - `"claude-opus-5-6"`

      Powerful intelligence for coding, knowledge work, and long-running agents

    - `"claude-sonnet-5-6"`

      Efficient model for coding and agents

    - `"claude-fable-5-2"`

      Built for the most ambitious work in coding, enterprise workflows, and the sciences

    - `"claude-haiku-5-5"`

      Fastest model for high-volume, real-time tasks

    - `"claude-sonnet-5-5"`

      Efficient model for coding and agents

    - `"claude-opus-5-5"`

      Powerful intelligence for coding, knowledge work, and long-running agents

    - `"claude-fable-5-1"`

      Frontier intelligence for ambitious tasks across coding, scientific discovery, and enterprise workflows

    - `"claude-sonnet-5"`

      Efficient model for coding and agents

    - `"claude-fable-5"`

      Next generation of intelligence for the hardest knowledge work and coding problems

    - `"claude-opus-5"`

      Powerful intelligence for long-running agents and coding

    - `"claude-opus-4-8"`

      Powerful intelligence for long-running agents and coding

    - `"claude-opus-4-7"`

      Powerful intelligence for long-running agents and coding

    - `"claude-opus-4-6"`

      Powerful intelligence for long-running agents and coding

    - `"claude-sonnet-4-6"`

      Best combination of speed and intelligence

    - `"claude-haiku-4-5"`

    - `"claude-haiku-4-5-20251001"`

    - `"claude-opus-4-5"`

      **Deprecated**: Will reach end-of-life on January 22, 2027. Please migrate to claude-opus-5-5. Visit https://docs.anthropic.com/en/docs/resources/model-deprecations for more information.

      Powerful intelligence for long-running agents and coding

    - `"claude-opus-4-5-20251101"`

      **Deprecated**: Will reach end-of-life on January 22, 2027. Please migrate to claude-opus-5-5. Visit https://docs.anthropic.com/en/docs/resources/model-deprecations for more information.

      Powerful intelligence for long-running agents and coding

    - `string`

  - `BetaManagedAgentsModelConfigParams object`

    An object that defines additional configuration control over model use

    - `id: BetaManagedAgentsModel`

      The model that will power your agent.

      See [models](https://docs.anthropic.com/en/docs/models-overview) for additional details and options.

    - `effort: optional "low" or "medium" or "high" or 2 more or BetaManagedAgentsEffortLow or BetaManagedAgentsEffortMedium or 3 more or null`

      How hard Claude works on each inference call. Accepts a bare level string (`"high"`) or `{"type": "high"}`. On create, omitting it resolves the per-model default; on update, omitting it leaves the stored value unchanged.

      - `"low"`

        Low effort. Favors latency over reasoning depth.

      - `"medium"`

        Medium effort. Balances latency and reasoning depth.

      - `"high"`

        High effort. Favors reasoning depth.

      - `"xhigh"`

        Extra-high effort. Not all models accept this level.

      - `"max"`

        Maximum effort. Favors reasoning depth over latency.

      - `BetaManagedAgentsEffortLow object`

        Low effort. Favors latency over reasoning depth.

        - `type: "low"`

      - `BetaManagedAgentsEffortMedium object`

        Medium effort. Balances latency and reasoning depth.

        - `type: "medium"`

      - `BetaManagedAgentsEffortHigh object`

        High effort. Favors reasoning depth.

        - `type: "high"`

      - `BetaManagedAgentsEffortXHigh object`

        Extra-high effort. Not all models accept this level.

        - `type: "xhigh"`

      - `BetaManagedAgentsEffortMax object`

        Maximum effort. Favors reasoning depth over latency.

        - `type: "max"`

    - `inference_geo: optional string or null`

      Geographic region for model inference. When unset, requests fall through to the workspace's default_inference_geo. On update, `model` is whole-object replacement — omitting inference_geo clears it.

    - `speed: optional "standard" or "fast" or null`

      Inference speed mode. `fast` provides significantly faster output token generation at premium pricing. Defaults to `standard`. Not all models support `fast`; invalid combinations are rejected at create time.

      - `"standard"`

      - `"fast"`

- `multiagent: optional BetaManagedAgentsMultiagentParams or null`

  Multiagent orchestration configuration. Full replacement. Omit to preserve; send null to clear.

  - `BetaManagedAgentsMultiagentCoordinatorParams object`

    Recommendation: use `multiagent_20261001` instead of `coordinator`. A coordinator topology: the session's primary thread orchestrates work by spawning session threads, each running an agent drawn from the `agents` roster.

    - `type: "coordinator"`

    - `agents: array of BetaManagedAgentsMultiagentRosterEntryParams`

      Agents the coordinator may spawn as session threads. 1–20 entries. Each entry is an agent ID string, a versioned `{"type":"agent","id","version"}` reference, or `{"type":"self"}` to allow recursive self-invocation. Entries must reference distinct agents (after resolving `self` and string forms); at most one `self`. Referenced agents must exist, must not be archived, and must not themselves have `multiagent` set (depth limit 1).

      - `string`

      - `BetaManagedAgentsAgentParams object`

        Specification for an Agent. Provide a specific `version` or use the short-form `agent="agent_id"` for the most recent version

        - `type: "agent"`

        - `id: string`

          The `agent` ID.

          minLength: 1, maxLength: 128

        - `version: optional number`

          The specific `agent` version to use. Omit to use the latest version. Must be at least 1 if specified.

          format: int32

      - `BetaManagedAgentsMultiagentSelfParams object`

        Sentinel roster entry meaning "the agent that owns this configuration". Resolved server-side to a concrete agent reference.

        - `type: "self"`

      - `BetaManagedAgentsAdvisorParams object`

        Platform advisor roster entry: a model the session's primary thread may consult mid-turn. At most one per roster; the entry occupies the roster name `anthropic.advisor`.

        - `type: "advisor"`

        - `model: string`

          A Claude model id. The model must be permitted as an advisor for this agent's model.

          minLength: 1, maxLength: 256

  - `BetaManagedAgentsMultiagent20261001Params object`

    Multiagent configuration with three members, each enabled or disabled on its own. On an update, if the agent's stored `multiagent` also has type `multiagent_20261001`, this configuration is merged into the stored one, level by level, instead of replacing it. A key that the update omits keeps its stored value. A key sent as null takes its default, on create as well, so `"workflows": null` enables workflows. An object sent with a `type` other than the stored one replaces the stored object, and the keys that it omits take their defaults. A `predefined_agents` list that is sent replaces the stored list. Every object that is sent needs its `type`, and an enabled `advisor` needs its `model`. Other validation applies to the merged result.

    - `type: "multiagent_20261001"`

    - `advisor: optional BetaManagedAgentsMultiagentAdvisorParams or null`

      Whether the session's primary thread can consult an advisor model. Defaults to disabled.

      - `BetaManagedAgentsMultiagentAdvisorEnabledParams object`

        The session's primary thread can consult `model` mid-turn.

        - `type: "enabled"`

        - `model: string`

          A Claude model id. The model must be permitted as an advisor for this agent's model.

          minLength: 1, maxLength: 256

      - `BetaManagedAgentsMultiagentAdvisorDisabledParams object`

        The agent has no advisor.

        - `type: "disabled"`

    - `subagents: optional BetaManagedAgentsMultiagentSubagentsParams or null`

      Whether the agent can spawn session threads. Defaults to enabled.

      - `BetaManagedAgentsMultiagentSubagentsEnabledParams object`

        The agent can spawn session threads. Each thread runs a predefined agent, which is a saved agent in `predefined_agents`, or an inline agent, which the agent defines when it spawns the thread and which is not saved. If `inline_agents` is disabled, `predefined_agents` must name at least one agent.

        - `type: "enabled"`

        - `inline_agents: optional BetaManagedAgentsMultiagentInlineAgentsParams or null`

          Whether the agent can define inline agents when it spawns session threads. Defaults to enabled.

          - `BetaManagedAgentsMultiagentInlineAgentsEnabledParams object`

            The agent can define inline agents.

            - `type: "enabled"`

          - `BetaManagedAgentsMultiagentInlineAgentsDisabledParams object`

            The agent cannot define inline agents.

            - `type: "disabled"`

        - `predefined_agents: optional array of BetaManagedAgentsMultiagentPredefinedAgentParams or null`

          Predefined agents that this agent can spawn as session threads. At most 20. Defaults to null. Null and an empty list both mean no predefined agents. This list is separate from `workflows.predefined_agents`, and an agent in one list is not added to the other.

          - `string`

          - `BetaManagedAgentsAgentParams object`

            Specification for an Agent. Provide a specific `version` or use the short-form `agent="agent_id"` for the most recent version

          - `BetaManagedAgentsMultiagentSelfParams object`

            Sentinel roster entry meaning "the agent that owns this configuration". Resolved server-side to a concrete agent reference.

      - `BetaManagedAgentsMultiagentSubagentsDisabledParams object`

        The agent cannot spawn session threads.

        - `type: "disabled"`

    - `workflows: optional BetaManagedAgentsMultiagentWorkflowsParams or null`

      Whether the agent can start workflow runs. Defaults to enabled.

      - `BetaManagedAgentsMultiagentWorkflowsEnabledParams object`

        The agent can start workflow runs. Each run follows a plan, a program that the agent writes. A plan can use predefined agents, which are the saved agents in `predefined_agents`, and inline agents, which it defines itself and which are not saved. If `inline_agents` is disabled, `predefined_agents` must name at least one agent.

        - `type: "enabled"`

        - `inline_agents: optional BetaManagedAgentsMultiagentInlineAgentsParams or null`

          Whether a run's plan can define inline agents. Defaults to enabled.

        - `predefined_agents: optional array of BetaManagedAgentsMultiagentPredefinedAgentParams or null`

          Predefined agents that a run's plan can use. At most 20. Defaults to null. Null and an empty list both mean no predefined agents. This list is separate from `subagents.predefined_agents`, and an agent in one list is not added to the other.

          - `string`

          - `BetaManagedAgentsAgentParams object`

            Specification for an Agent. Provide a specific `version` or use the short-form `agent="agent_id"` for the most recent version

          - `BetaManagedAgentsMultiagentSelfParams object`

            Sentinel roster entry meaning "the agent that owns this configuration". Resolved server-side to a concrete agent reference.

      - `BetaManagedAgentsMultiagentWorkflowsDisabledParams object`

        The agent cannot start workflow runs.

        - `type: "disabled"`

- `name: optional string`

  Human-readable name. Must be non-empty. Omit to preserve. Cannot be cleared.

  maxLength: 256

- `skills: optional array of BetaManagedAgentsSkillParams or null`

  Skills. Full replacement. Omit to preserve; send empty array or null to clear.

  - `BetaManagedAgentsAnthropicSkillParams object`

    An Anthropic-managed skill.

    - `type: "anthropic"`

    - `skill_id: string`

      Identifier of the Anthropic skill (e.g., "xlsx").

      minLength: 1, maxLength: 64

    - `version: optional string or null`

      Version to pin. Defaults to latest if omitted.

      minLength: 1, maxLength: 64

  - `BetaManagedAgentsCustomSkillParams object`

    A user-created custom skill.

    - `type: "custom"`

    - `skill_id: string`

      Tagged ID of the custom skill (e.g., "skill_01XJ5...").

      minLength: 1, maxLength: 64

    - `version: optional string or null`

      Version to pin. Defaults to latest if omitted.

      minLength: 1, maxLength: 64

- `system: optional string or null`

  System prompt. Up to 400,000 bytes of UTF-8 text. Omit to preserve; send empty string or null to clear.

- `tools: optional array of BetaManagedAgentsAgentToolset20260401Params or BetaManagedAgentsMCPToolsetParams or BetaManagedAgentsCustomToolParams or null`

  Tool configurations available to the agent. Full replacement. Omit to preserve; send empty array or null to clear. Maximum of 256 tools across all toolsets allowed.

  - `BetaManagedAgentsAgentToolset20260401Params object`

    Configuration for built-in agent tools. Use this to enable or disable groups of tools available to the agent.

    - `type: "agent_toolset_20260401"`

    - `configs: optional array of BetaManagedAgentsAgentToolConfigParams`

      Per-tool configuration overrides.

      - `BetaManagedAgentsBashToolConfigParams object`

        Configuration override for the bash tool.

        - `type: optional "bash"`

        - `name: "bash"`

          Must be "bash".

        - `enabled: optional boolean or null`

          Whether this tool is enabled and available to Claude. Overrides the default_config setting.

        - `permission_policy: optional BetaManagedAgentsAlwaysAllowPolicy or BetaManagedAgentsAlwaysAskPolicy or BetaManagedAgentsAutoPolicy or null`

          Permission policy for this tool. Controls whether tool calls are auto-approved or require confirmation.

          - `BetaManagedAgentsAlwaysAllowPolicy object`

            Tool calls are automatically approved without user confirmation.

            - `type: "always_allow"`

          - `BetaManagedAgentsAlwaysAskPolicy object`

            Tool calls require user confirmation before execution.

            - `type: "always_ask"`

          - `BetaManagedAgentsAutoPolicy object`

            The server decides each tool call individually: it judges, from the tool, its input, and the session content so far, whether the call is safe to execute or high-risk, and evaluates it to allow when judged safe and to deny when judged high-risk. A call the server cannot reach a judgement on evaluates to ask, or for some causes to deny, for example when the organization is out of credits or has reached a spend limit.

            - `type: "auto"`

      - `BetaManagedAgentsEditToolConfigParams object`

        Configuration override for the edit tool.

        - `type: optional "edit"`

        - `name: "edit"`

          Must be "edit".

        - `enabled: optional boolean or null`

          Whether this tool is enabled and available to Claude. Overrides the default_config setting.

        - `permission_policy: optional BetaManagedAgentsAlwaysAllowPolicy or BetaManagedAgentsAlwaysAskPolicy or BetaManagedAgentsAutoPolicy or null`

          Permission policy for this tool. Controls whether tool calls are auto-approved or require confirmation.

          - `BetaManagedAgentsAlwaysAllowPolicy object`

            Tool calls are automatically approved without user confirmation.

          - `BetaManagedAgentsAlwaysAskPolicy object`

            Tool calls require user confirmation before execution.

          - `BetaManagedAgentsAutoPolicy object`

            The server decides each tool call individually: it judges, from the tool, its input, and the session content so far, whether the call is safe to execute or high-risk, and evaluates it to allow when judged safe and to deny when judged high-risk. A call the server cannot reach a judgement on evaluates to ask, or for some causes to deny, for example when the organization is out of credits or has reached a spend limit.

      - `BetaManagedAgentsReadToolConfigParams object`

        Configuration override for the read tool.

        - `type: optional "read"`

        - `name: "read"`

          Must be "read".

        - `enabled: optional boolean or null`

          Whether this tool is enabled and available to Claude. Overrides the default_config setting.

        - `permission_policy: optional BetaManagedAgentsAlwaysAllowPolicy or BetaManagedAgentsAlwaysAskPolicy or BetaManagedAgentsAutoPolicy or null`

          Permission policy for this tool. Controls whether tool calls are auto-approved or require confirmation.

          - `BetaManagedAgentsAlwaysAllowPolicy object`

            Tool calls are automatically approved without user confirmation.

          - `BetaManagedAgentsAlwaysAskPolicy object`

            Tool calls require user confirmation before execution.

          - `BetaManagedAgentsAutoPolicy object`

            The server decides each tool call individually: it judges, from the tool, its input, and the session content so far, whether the call is safe to execute or high-risk, and evaluates it to allow when judged safe and to deny when judged high-risk. A call the server cannot reach a judgement on evaluates to ask, or for some causes to deny, for example when the organization is out of credits or has reached a spend limit.

      - `BetaManagedAgentsWriteToolConfigParams object`

        Configuration override for the write tool.

        - `type: optional "write"`

        - `name: "write"`

          Must be "write".

        - `enabled: optional boolean or null`

          Whether this tool is enabled and available to Claude. Overrides the default_config setting.

        - `permission_policy: optional BetaManagedAgentsAlwaysAllowPolicy or BetaManagedAgentsAlwaysAskPolicy or BetaManagedAgentsAutoPolicy or null`

          Permission policy for this tool. Controls whether tool calls are auto-approved or require confirmation.

          - `BetaManagedAgentsAlwaysAllowPolicy object`

            Tool calls are automatically approved without user confirmation.

          - `BetaManagedAgentsAlwaysAskPolicy object`

            Tool calls require user confirmation before execution.

          - `BetaManagedAgentsAutoPolicy object`

            The server decides each tool call individually: it judges, from the tool, its input, and the session content so far, whether the call is safe to execute or high-risk, and evaluates it to allow when judged safe and to deny when judged high-risk. A call the server cannot reach a judgement on evaluates to ask, or for some causes to deny, for example when the organization is out of credits or has reached a spend limit.

      - `BetaManagedAgentsGlobToolConfigParams object`

        Configuration override for the glob tool.

        - `type: optional "glob"`

        - `name: "glob"`

          Must be "glob".

        - `enabled: optional boolean or null`

          Whether this tool is enabled and available to Claude. Overrides the default_config setting.

        - `permission_policy: optional BetaManagedAgentsAlwaysAllowPolicy or BetaManagedAgentsAlwaysAskPolicy or BetaManagedAgentsAutoPolicy or null`

          Permission policy for this tool. Controls whether tool calls are auto-approved or require confirmation.

          - `BetaManagedAgentsAlwaysAllowPolicy object`

            Tool calls are automatically approved without user confirmation.

          - `BetaManagedAgentsAlwaysAskPolicy object`

            Tool calls require user confirmation before execution.

          - `BetaManagedAgentsAutoPolicy object`

            The server decides each tool call individually: it judges, from the tool, its input, and the session content so far, whether the call is safe to execute or high-risk, and evaluates it to allow when judged safe and to deny when judged high-risk. A call the server cannot reach a judgement on evaluates to ask, or for some causes to deny, for example when the organization is out of credits or has reached a spend limit.

      - `BetaManagedAgentsGrepToolConfigParams object`

        Configuration override for the grep tool.

        - `type: optional "grep"`

        - `name: "grep"`

          Must be "grep".

        - `enabled: optional boolean or null`

          Whether this tool is enabled and available to Claude. Overrides the default_config setting.

        - `permission_policy: optional BetaManagedAgentsAlwaysAllowPolicy or BetaManagedAgentsAlwaysAskPolicy or BetaManagedAgentsAutoPolicy or null`

          Permission policy for this tool. Controls whether tool calls are auto-approved or require confirmation.

          - `BetaManagedAgentsAlwaysAllowPolicy object`

            Tool calls are automatically approved without user confirmation.

          - `BetaManagedAgentsAlwaysAskPolicy object`

            Tool calls require user confirmation before execution.

          - `BetaManagedAgentsAutoPolicy object`

            The server decides each tool call individually: it judges, from the tool, its input, and the session content so far, whether the call is safe to execute or high-risk, and evaluates it to allow when judged safe and to deny when judged high-risk. A call the server cannot reach a judgement on evaluates to ask, or for some causes to deny, for example when the organization is out of credits or has reached a spend limit.

      - `BetaManagedAgentsWebFetchToolConfigParams object`

        Configuration override for the web_fetch tool.

        - `type: optional "web_fetch"`

        - `name: "web_fetch"`

          Must be "web_fetch".

        - `allowed_domains: optional array of string`

          Only fetch URLs whose host is one of these domains or a subdomain of one. Each entry is a plain hostname like "docs.example.com" (no scheme, port, or path). At most 64 entries; an empty list is rejected (omit the field instead). Cannot be combined with blocked_domains.

        - `blocked_domains: optional array of string`

          Never fetch URLs whose host is one of these domains or a subdomain of one. Each entry is a plain hostname like "ads.example.com" (no scheme, port, or path). At most 64 entries; an empty list is rejected (omit the field instead). Cannot be combined with allowed_domains.

        - `enabled: optional boolean or null`

          Whether this tool is enabled and available to Claude. Overrides the default_config setting.

        - `max_content_tokens: optional number or null`

          Maximum number of tokens of fetched text content to include in context per call. Does not apply to binary content such as PDFs.

          format: int32

        - `permission_policy: optional BetaManagedAgentsAlwaysAllowPolicy or BetaManagedAgentsAlwaysAskPolicy or BetaManagedAgentsAutoPolicy or null`

          Permission policy for this tool. Controls whether tool calls are auto-approved or require confirmation.

          - `BetaManagedAgentsAlwaysAllowPolicy object`

            Tool calls are automatically approved without user confirmation.

          - `BetaManagedAgentsAlwaysAskPolicy object`

            Tool calls require user confirmation before execution.

          - `BetaManagedAgentsAutoPolicy object`

            The server decides each tool call individually: it judges, from the tool, its input, and the session content so far, whether the call is safe to execute or high-risk, and evaluates it to allow when judged safe and to deny when judged high-risk. A call the server cannot reach a judgement on evaluates to ask, or for some causes to deny, for example when the organization is out of credits or has reached a spend limit.

        - `url_sources: optional BetaManagedAgentsWebFetchURLSourcesParams or null`

          Which sources contribute URLs the tool may fetch. Omit to allow every source.

          - `client_tool_results: optional BetaManagedAgentsWebFetchURLSourceToolFilterParams or null`

            Which custom tools' results contribute URLs that may be fetched: "all" (the default), "none", or an only or except list. Each name in a list must be a custom tool in the same tools array.

            - `BetaManagedAgentsWebFetchURLSourceShorthand = "all" or "none"`

              String form of a url_sources value that has no field other than its type: "all" means {"type": "all"} and "none" means {"type": "none"}.

              - `"all"`

              - `"none"`

            - `BetaManagedAgentsWebFetchURLSourceToolFilter = BetaManagedAgentsWebFetchURLSourceAll or BetaManagedAgentsWebFetchURLSourceNone or BetaManagedAgentsWebFetchURLSourceOnly or BetaManagedAgentsWebFetchURLSourceExcept`

              Which tools' results contribute URLs that may be fetched.

              - `BetaManagedAgentsWebFetchURLSourceAll object`

                Every URL from this source may be fetched. This is the default.

                - `type: "all"`

              - `BetaManagedAgentsWebFetchURLSourceNone object`

                This source contributes no URLs that may be fetched.

                - `type: "none"`

              - `BetaManagedAgentsWebFetchURLSourceOnly object`

                Only the named tools' results contribute URLs that may be fetched.

                - `type: "only"`

                - `tools: array of BetaManagedAgentsWebFetchURLSourceToolReference`

                  The tools whose results contribute. Between 1 and 128 entries, each with a different name. An empty list is rejected; use "none" to allow no tool's results.

                  - `type: "tool_reference"`

                    Must be "tool_reference".

                  - `name: string`

                    Name of the tool. Compared exactly, so upper and lower case letters are different.

                    minLength: 1, maxLength: 128

              - `BetaManagedAgentsWebFetchURLSourceExcept object`

                Every tool's results contribute URLs that may be fetched, except the named tools' results.

                - `type: "except"`

                - `tools: array of BetaManagedAgentsWebFetchURLSourceToolReference`

                  The tools whose results do not contribute. Between 1 and 128 entries, each with a different name. An empty list is rejected; use "all" to leave out no tool's results.

                  - `type: "tool_reference"`

                    Must be "tool_reference".

                  - `name: string`

                    Name of the tool. Compared exactly, so upper and lower case letters are different.

                    minLength: 1, maxLength: 128

          - `server_tool_results: optional BetaManagedAgentsWebFetchURLSourceToolFilterParams or null`

            Which of the web_search and web_fetch tools' results contribute URLs that may be fetched: "all" (the default), "none", or an only or except list. Each name in a list must be "web_search" or "web_fetch".

          - `user_input: optional BetaManagedAgentsWebFetchURLSourceUserInputParams or null`

            Whether URLs in the text of user messages may be fetched: "all" (the default) or "none".

            - `BetaManagedAgentsWebFetchURLSourceShorthand = "all" or "none"`

              String form of a url_sources value that has no field other than its type: "all" means {"type": "all"} and "none" means {"type": "none"}.

            - `BetaManagedAgentsWebFetchURLSourceUserInput = BetaManagedAgentsWebFetchURLSourceAll or BetaManagedAgentsWebFetchURLSourceNone`

              Whether URLs in the text of user messages may be fetched.

              - `BetaManagedAgentsWebFetchURLSourceAll object`

                Every URL from this source may be fetched. This is the default.

              - `BetaManagedAgentsWebFetchURLSourceNone object`

                This source contributes no URLs that may be fetched.

      - `BetaManagedAgentsWebSearchToolConfigParams object`

        Configuration override for the web_search tool.

        - `type: optional "web_search"`

        - `name: "web_search"`

          Must be "web_search".

        - `allowed_domains: optional array of string`

          Only return search results whose host is one of these domains or a subdomain of one. Each entry is a plain hostname like "docs.example.com" (no scheme or port; an optional path suffix is accepted). At most 64 entries; an empty list is rejected (omit the field instead). Cannot be combined with blocked_domains.

        - `blocked_domains: optional array of string`

          Never return search results whose host is one of these domains or a subdomain of one. Each entry is a plain hostname like "ads.example.com" (no scheme or port; an optional path suffix is accepted). At most 64 entries; an empty list is rejected (omit the field instead). Cannot be combined with allowed_domains.

        - `enabled: optional boolean or null`

          Whether this tool is enabled and available to Claude. Overrides the default_config setting.

        - `permission_policy: optional BetaManagedAgentsAlwaysAllowPolicy or BetaManagedAgentsAlwaysAskPolicy or BetaManagedAgentsAutoPolicy or null`

          Permission policy for this tool. Controls whether tool calls are auto-approved or require confirmation.

          - `BetaManagedAgentsAlwaysAllowPolicy object`

            Tool calls are automatically approved without user confirmation.

          - `BetaManagedAgentsAlwaysAskPolicy object`

            Tool calls require user confirmation before execution.

          - `BetaManagedAgentsAutoPolicy object`

            The server decides each tool call individually: it judges, from the tool, its input, and the session content so far, whether the call is safe to execute or high-risk, and evaluates it to allow when judged safe and to deny when judged high-risk. A call the server cannot reach a judgement on evaluates to ask, or for some causes to deny, for example when the organization is out of credits or has reached a spend limit.

        - `user_location: optional BetaManagedAgentsUserLocation or null`

          Approximate user location for search result localization.

          - `type: "approximate"`

            Location precision. Only "approximate" is supported.

          - `city: optional string or null`

            City name.

            minLength: 1, maxLength: 255

          - `country: optional string or null`

            Two-letter ISO 3166-1 country code, uppercase.

            pattern: ^[A-Z]{2}$

          - `region: optional string or null`

            Region or state name.

            minLength: 1, maxLength: 255

          - `timezone: optional string or null`

            IANA timezone identifier, e.g. "America/Los_Angeles".

            minLength: 1, maxLength: 255

    - `default_config: optional BetaManagedAgentsAgentToolsetDefaultConfigParams or null`

      Default configuration applied to all tools in this set.

      - `enabled: optional boolean or null`

        Whether tools are enabled and available to Claude by default. Defaults to true if not specified.

      - `permission_policy: optional BetaManagedAgentsAlwaysAllowPolicy or BetaManagedAgentsAlwaysAskPolicy or BetaManagedAgentsAutoPolicy or null`

        Default permission policy for tools. Controls whether tool calls are auto-approved or require confirmation.

        - `BetaManagedAgentsAlwaysAllowPolicy object`

          Tool calls are automatically approved without user confirmation.

        - `BetaManagedAgentsAlwaysAskPolicy object`

          Tool calls require user confirmation before execution.

        - `BetaManagedAgentsAutoPolicy object`

          The server decides each tool call individually: it judges, from the tool, its input, and the session content so far, whether the call is safe to execute or high-risk, and evaluates it to allow when judged safe and to deny when judged high-risk. A call the server cannot reach a judgement on evaluates to ask, or for some causes to deny, for example when the organization is out of credits or has reached a spend limit.

  - `BetaManagedAgentsMCPToolsetParams object`

    Configuration for tools from an MCP server defined in `mcp_servers`.

    - `type: "mcp_toolset"`

    - `mcp_server_name: string`

      Name of the MCP server. Must match a server name from the mcp_servers array. 1-255 characters.

      minLength: 1, maxLength: 255

    - `configs: optional array of BetaManagedAgentsMCPToolConfigParams`

      Per-tool configuration overrides.

      - `name: string`

        Name of the MCP tool to configure. 1-128 characters.

        minLength: 1, maxLength: 128

      - `enabled: optional boolean or null`

        Whether this tool is enabled. Overrides the `default_config` setting.

      - `permission_policy: optional BetaManagedAgentsAlwaysAllowPolicy or BetaManagedAgentsAlwaysAskPolicy or BetaManagedAgentsAutoPolicy or null`

        Permission policy for this tool. Overrides the `default_config` setting.

        - `BetaManagedAgentsAlwaysAllowPolicy object`

          Tool calls are automatically approved without user confirmation.

        - `BetaManagedAgentsAlwaysAskPolicy object`

          Tool calls require user confirmation before execution.

        - `BetaManagedAgentsAutoPolicy object`

          The server decides each tool call individually: it judges, from the tool, its input, and the session content so far, whether the call is safe to execute or high-risk, and evaluates it to allow when judged safe and to deny when judged high-risk. A call the server cannot reach a judgement on evaluates to ask, or for some causes to deny, for example when the organization is out of credits or has reached a spend limit.

    - `default_config: optional BetaManagedAgentsMCPToolsetDefaultConfigParams or null`

      Default configuration for all tools from this server.

      - `enabled: optional boolean or null`

        Whether tools are enabled by default. Defaults to true if not specified.

      - `permission_policy: optional BetaManagedAgentsAlwaysAllowPolicy or BetaManagedAgentsAlwaysAskPolicy or BetaManagedAgentsAutoPolicy or null`

        Default permission policy for tools from this server.

        - `BetaManagedAgentsAlwaysAllowPolicy object`

          Tool calls are automatically approved without user confirmation.

        - `BetaManagedAgentsAlwaysAskPolicy object`

          Tool calls require user confirmation before execution.

        - `BetaManagedAgentsAutoPolicy object`

          The server decides each tool call individually: it judges, from the tool, its input, and the session content so far, whether the call is safe to execute or high-risk, and evaluates it to allow when judged safe and to deny when judged high-risk. A call the server cannot reach a judgement on evaluates to ask, or for some causes to deny, for example when the organization is out of credits or has reached a spend limit.

  - `BetaManagedAgentsCustomToolParams object`

    A custom tool that the API client runs rather than the agent. Calls reach the client as `agent.custom_tool_use` events, and each event says what the client does next. The tool's `permission_policy` sets how the server decides each call: it allows the call (`always_allow`), asks for a `user.tool_confirmation` first (`always_ask`), or judges each call and can allow it, ask or refuse it (`auto`).

    - `type: "custom"`

    - `description: string`

      Description of what the tool does, shown to the agent to help it decide when to use the tool.

      minLength: 1

    - `input_schema: BetaManagedAgentsCustomToolInputSchema`

      JSON Schema defining the expected input parameters for the tool.

      - `type: "object"`

      - `properties: optional map[unknown] or null`

      - `required: optional array of string or null`

    - `name: string`

      Unique name for the tool. 1-128 characters; letters, digits, underscores, and hyphens.

      minLength: 1, maxLength: 128, pattern: ^[a-zA-Z0-9_-]{1,128}$

    - `permission_policy: optional BetaManagedAgentsAlwaysAllowPolicy or BetaManagedAgentsAlwaysAskPolicy or BetaManagedAgentsAutoPolicy or null`

      Permission policy for this tool, evaluated by the server for each call. The decision is in `evaluated_permission` on the call's `agent.custom_tool_use` event. On allow the client runs the tool and sends `user.custom_tool_result`. On ask the client first answers with `user.tool_confirmation` naming the event id and, if it allowed the call, runs the tool and sends `user.custom_tool_result` for the same id. On deny the client does not run the tool: the server closes the call with an error result itself, any result the client sends for that id has no effect, and the agent continues. Defaults to always_allow.

      - `BetaManagedAgentsAlwaysAllowPolicy object`

        Tool calls are automatically approved without user confirmation.

      - `BetaManagedAgentsAlwaysAskPolicy object`

        Tool calls require user confirmation before execution.

      - `BetaManagedAgentsAutoPolicy object`

        The server decides each tool call individually: it judges, from the tool, its input, and the session content so far, whether the call is safe to execute or high-risk, and evaluates it to allow when judged safe and to deny when judged high-risk. A call the server cannot reach a judgement on evaluates to ask, or for some causes to deny, for example when the organization is out of credits or has reached a spend limit.

- `version: optional number`

  The agent's current version, used to prevent concurrent overwrites. Obtain this value from a create or retrieve response. Must be at least 1 if specified. When supplied, the request fails if it does not match the server's current version; omit to apply the update unconditionally.

  format: int32

### Returns

- `BetaManagedAgentsAgent object`

  A Managed Agents `agent`.

  - `type: "agent"`

  - `id: string`

  - `archived_at: string or null`

    When the agent was archived. Null if not archived.

    format: date-time

  - `created_at: string`

    A timestamp in RFC 3339 format

    format: date-time

  - `description: string or null`

  - `execution_identity: BetaManagedAgentsExecutionIdentity`

    Execution principal for runs of this agent. Always present; `{"type": "service_account"}` when runs carry no customer-named principal.

    - `BetaManagedAgentsAWSRoleExecutionIdentity object`

      An AWS IAM role principal as returned in API responses.

      - `type: "aws_role"`

      - `role_arn: string`

        The IAM role's ARN.

    - `BetaManagedAgentsServiceAccountExecutionIdentity object`

      The Anthropic-managed service account as returned in API responses.

      - `type: "service_account"`

  - `mcp_servers: array of BetaManagedAgentsMCPServerURLDefinition`

    - `type: "url"`

    - `name: string`

    - `url: string`

  - `metadata: map[string]`

  - `model: BetaManagedAgentsModelConfig`

    Model identifier and configuration.

    - `id: BetaManagedAgentsModel`

      The model that will power your agent.

      See [models](https://docs.anthropic.com/en/docs/models-overview) for additional details and options.

      - `"claude-opus-5-6"`

        Powerful intelligence for coding, knowledge work, and long-running agents

      - `"claude-sonnet-5-6"`

        Efficient model for coding and agents

      - `"claude-fable-5-2"`

        Built for the most ambitious work in coding, enterprise workflows, and the sciences

      - `"claude-haiku-5-5"`

        Fastest model for high-volume, real-time tasks

      - `"claude-sonnet-5-5"`

        Efficient model for coding and agents

      - `"claude-opus-5-5"`

        Powerful intelligence for coding, knowledge work, and long-running agents

      - `"claude-fable-5-1"`

        Frontier intelligence for ambitious tasks across coding, scientific discovery, and enterprise workflows

      - `"claude-sonnet-5"`

        Efficient model for coding and agents

      - `"claude-fable-5"`

        Next generation of intelligence for the hardest knowledge work and coding problems

      - `"claude-opus-5"`

        Powerful intelligence for long-running agents and coding

      - `"claude-opus-4-8"`

        Powerful intelligence for long-running agents and coding

      - `"claude-opus-4-7"`

        Powerful intelligence for long-running agents and coding

      - `"claude-opus-4-6"`

        Powerful intelligence for long-running agents and coding

      - `"claude-sonnet-4-6"`

        Best combination of speed and intelligence

      - `"claude-haiku-4-5"`

      - `"claude-haiku-4-5-20251001"`

      - `"claude-opus-4-5"`

        **Deprecated**: Will reach end-of-life on January 22, 2027. Please migrate to claude-opus-5-5. Visit https://docs.anthropic.com/en/docs/resources/model-deprecations for more information.

        Powerful intelligence for long-running agents and coding

      - `"claude-opus-4-5-20251101"`

        **Deprecated**: Will reach end-of-life on January 22, 2027. Please migrate to claude-opus-5-5. Visit https://docs.anthropic.com/en/docs/resources/model-deprecations for more information.

        Powerful intelligence for long-running agents and coding

      - `string`

    - `effort: optional BetaManagedAgentsEffortLow or BetaManagedAgentsEffortMedium or BetaManagedAgentsEffortHigh or 2 more`

      How hard Claude works on each inference call. One of `low`, `medium`, `high`, `xhigh`, `max`. Always present; resolved to the per-model default at save time when not supplied.

      - `BetaManagedAgentsEffortLow object`

        Low effort. Favors latency over reasoning depth.

        - `type: "low"`

      - `BetaManagedAgentsEffortMedium object`

        Medium effort. Balances latency and reasoning depth.

        - `type: "medium"`

      - `BetaManagedAgentsEffortHigh object`

        High effort. Favors reasoning depth.

        - `type: "high"`

      - `BetaManagedAgentsEffortXHigh object`

        Extra-high effort. Not all models accept this level.

        - `type: "xhigh"`

      - `BetaManagedAgentsEffortMax object`

        Maximum effort. Favors reasoning depth over latency.

        - `type: "max"`

    - `inference_geo: optional string`

      Geographic region for model inference. When unset, requests fall through to the workspace's default_inference_geo.

    - `speed: optional "standard" or "fast"`

      Inference speed mode. `fast` provides significantly faster output token generation at premium pricing. Defaults to `standard`. Not all models support `fast`; invalid combinations are rejected at create time.

      - `"standard"`

      - `"fast"`

  - `multiagent: BetaManagedAgentsMultiagent or null`

    Multiagent orchestration configuration. Null when the agent is single-threaded.

    - `BetaManagedAgentsMultiagentCoordinator object`

      Resolved coordinator topology with a concrete agent roster.

      - `type: "coordinator"`

      - `agents: array of BetaManagedAgentsAgentReference or BetaManagedAgentsAdvisor`

        Agents the coordinator may spawn as session threads, each resolved to a specific version.

        - `BetaManagedAgentsAgentReference object`

          A resolved agent reference with a concrete version.

          - `type: "agent"`

          - `id: string`

          - `version: number`

            format: int32

        - `BetaManagedAgentsAdvisor object`

          Platform advisor roster entry: a model the session's primary thread may consult mid-turn.

          - `type: "advisor"`

          - `model: string`

            The advisor model id.

    - `BetaManagedAgentsMultiagent20261001 object`

      Resolved multiagent configuration with three members, each enabled or disabled on its own.

      - `type: "multiagent_20261001"`

      - `advisor: BetaManagedAgentsMultiagentAdvisor`

        Whether the session's primary thread can consult an advisor model.

        - `BetaManagedAgentsMultiagentAdvisorEnabled object`

          The session's primary thread can consult `model` mid-turn.

          - `type: "enabled"`

          - `model: string`

            The advisor model id.

        - `BetaManagedAgentsMultiagentAdvisorDisabled object`

          The agent has no advisor.

          - `type: "disabled"`

      - `subagents: BetaManagedAgentsMultiagentSubagents`

        Whether the agent can spawn session threads.

        - `BetaManagedAgentsMultiagentSubagentsEnabled object`

          The agent can spawn session threads.

          - `type: "enabled"`

          - `inline_agents: BetaManagedAgentsMultiagentInlineAgents`

            Whether the agent can define inline agents, which are not saved, when it spawns session threads.

            - `BetaManagedAgentsMultiagentInlineAgentsEnabled object`

              The agent can define inline agents.

              - `type: "enabled"`

            - `BetaManagedAgentsMultiagentInlineAgentsDisabled object`

              The agent cannot define inline agents.

              - `type: "disabled"`

          - `predefined_agents: array of BetaManagedAgentsAgentReference`

            Predefined agents, which are saved agents that this agent can spawn as session threads, each resolved to a specific version.

            - `type: "agent"`

            - `id: string`

            - `version: number`

              format: int32

        - `BetaManagedAgentsMultiagentSubagentsDisabled object`

          The agent cannot spawn session threads.

          - `type: "disabled"`

      - `workflows: BetaManagedAgentsMultiagentWorkflows`

        Whether the agent can start workflow runs.

        - `BetaManagedAgentsMultiagentWorkflowsEnabled object`

          The agent can start workflow runs.

          - `type: "enabled"`

          - `inline_agents: BetaManagedAgentsMultiagentInlineAgents`

            Whether a run's plan can define inline agents, which are not saved.

          - `predefined_agents: array of BetaManagedAgentsAgentReference`

            Predefined agents, which are saved agents that a run's plan can use, each resolved to a specific version.

            - `type: "agent"`

            - `id: string`

            - `version: number`

              format: int32

        - `BetaManagedAgentsMultiagentWorkflowsDisabled object`

          The agent cannot start workflow runs.

          - `type: "disabled"`

  - `name: string`

  - `skills: array of BetaManagedAgentsAnthropicSkill or BetaManagedAgentsCustomSkill`

    - `BetaManagedAgentsAnthropicSkill object`

      A resolved Anthropic-managed skill.

      - `type: "anthropic"`

      - `skill_id: string`

      - `version: string`

    - `BetaManagedAgentsCustomSkill object`

      A resolved user-created custom skill.

      - `type: "custom"`

      - `skill_id: string`

      - `version: string`

  - `system: string or null`

  - `tools: array of BetaManagedAgentsAgentToolset20260401 or BetaManagedAgentsMCPToolset or BetaManagedAgentsCustomTool`

    - `BetaManagedAgentsAgentToolset20260401 object`

      - `type: "agent_toolset_20260401"`

      - `configs: array of BetaManagedAgentsAgentToolConfig`

        - `BetaManagedAgentsBashToolConfig object`

          Configuration for the bash tool.

          - `type: "bash"`

          - `enabled: boolean`

          - `name: "bash"`

          - `permission_policy: BetaManagedAgentsAlwaysAllowPolicy or BetaManagedAgentsAlwaysAskPolicy or BetaManagedAgentsAutoPolicy`

            Permission policy for tool execution.

            - `BetaManagedAgentsAlwaysAllowPolicy object`

              Tool calls are automatically approved without user confirmation.

              - `type: "always_allow"`

            - `BetaManagedAgentsAlwaysAskPolicy object`

              Tool calls require user confirmation before execution.

              - `type: "always_ask"`

            - `BetaManagedAgentsAutoPolicy object`

              The server decides each tool call individually: it judges, from the tool, its input, and the session content so far, whether the call is safe to execute or high-risk, and evaluates it to allow when judged safe and to deny when judged high-risk. A call the server cannot reach a judgement on evaluates to ask, or for some causes to deny, for example when the organization is out of credits or has reached a spend limit.

              - `type: "auto"`

        - `BetaManagedAgentsEditToolConfig object`

          Configuration for the edit tool.

          - `type: "edit"`

          - `enabled: boolean`

          - `name: "edit"`

          - `permission_policy: BetaManagedAgentsAlwaysAllowPolicy or BetaManagedAgentsAlwaysAskPolicy or BetaManagedAgentsAutoPolicy`

            Permission policy for tool execution.

            - `BetaManagedAgentsAlwaysAllowPolicy object`

              Tool calls are automatically approved without user confirmation.

            - `BetaManagedAgentsAlwaysAskPolicy object`

              Tool calls require user confirmation before execution.

            - `BetaManagedAgentsAutoPolicy object`

              The server decides each tool call individually: it judges, from the tool, its input, and the session content so far, whether the call is safe to execute or high-risk, and evaluates it to allow when judged safe and to deny when judged high-risk. A call the server cannot reach a judgement on evaluates to ask, or for some causes to deny, for example when the organization is out of credits or has reached a spend limit.

        - `BetaManagedAgentsReadToolConfig object`

          Configuration for the read tool.

          - `type: "read"`

          - `enabled: boolean`

          - `name: "read"`

          - `permission_policy: BetaManagedAgentsAlwaysAllowPolicy or BetaManagedAgentsAlwaysAskPolicy or BetaManagedAgentsAutoPolicy`

            Permission policy for tool execution.

            - `BetaManagedAgentsAlwaysAllowPolicy object`

              Tool calls are automatically approved without user confirmation.

            - `BetaManagedAgentsAlwaysAskPolicy object`

              Tool calls require user confirmation before execution.

            - `BetaManagedAgentsAutoPolicy object`

              The server decides each tool call individually: it judges, from the tool, its input, and the session content so far, whether the call is safe to execute or high-risk, and evaluates it to allow when judged safe and to deny when judged high-risk. A call the server cannot reach a judgement on evaluates to ask, or for some causes to deny, for example when the organization is out of credits or has reached a spend limit.

        - `BetaManagedAgentsWriteToolConfig object`

          Configuration for the write tool.

          - `type: "write"`

          - `enabled: boolean`

          - `name: "write"`

          - `permission_policy: BetaManagedAgentsAlwaysAllowPolicy or BetaManagedAgentsAlwaysAskPolicy or BetaManagedAgentsAutoPolicy`

            Permission policy for tool execution.

            - `BetaManagedAgentsAlwaysAllowPolicy object`

              Tool calls are automatically approved without user confirmation.

            - `BetaManagedAgentsAlwaysAskPolicy object`

              Tool calls require user confirmation before execution.

            - `BetaManagedAgentsAutoPolicy object`

              The server decides each tool call individually: it judges, from the tool, its input, and the session content so far, whether the call is safe to execute or high-risk, and evaluates it to allow when judged safe and to deny when judged high-risk. A call the server cannot reach a judgement on evaluates to ask, or for some causes to deny, for example when the organization is out of credits or has reached a spend limit.

        - `BetaManagedAgentsGlobToolConfig object`

          Configuration for the glob tool.

          - `type: "glob"`

          - `enabled: boolean`

          - `name: "glob"`

          - `permission_policy: BetaManagedAgentsAlwaysAllowPolicy or BetaManagedAgentsAlwaysAskPolicy or BetaManagedAgentsAutoPolicy`

            Permission policy for tool execution.

            - `BetaManagedAgentsAlwaysAllowPolicy object`

              Tool calls are automatically approved without user confirmation.

            - `BetaManagedAgentsAlwaysAskPolicy object`

              Tool calls require user confirmation before execution.

            - `BetaManagedAgentsAutoPolicy object`

              The server decides each tool call individually: it judges, from the tool, its input, and the session content so far, whether the call is safe to execute or high-risk, and evaluates it to allow when judged safe and to deny when judged high-risk. A call the server cannot reach a judgement on evaluates to ask, or for some causes to deny, for example when the organization is out of credits or has reached a spend limit.

        - `BetaManagedAgentsGrepToolConfig object`

          Configuration for the grep tool.

          - `type: "grep"`

          - `enabled: boolean`

          - `name: "grep"`

          - `permission_policy: BetaManagedAgentsAlwaysAllowPolicy or BetaManagedAgentsAlwaysAskPolicy or BetaManagedAgentsAutoPolicy`

            Permission policy for tool execution.

            - `BetaManagedAgentsAlwaysAllowPolicy object`

              Tool calls are automatically approved without user confirmation.

            - `BetaManagedAgentsAlwaysAskPolicy object`

              Tool calls require user confirmation before execution.

            - `BetaManagedAgentsAutoPolicy object`

              The server decides each tool call individually: it judges, from the tool, its input, and the session content so far, whether the call is safe to execute or high-risk, and evaluates it to allow when judged safe and to deny when judged high-risk. A call the server cannot reach a judgement on evaluates to ask, or for some causes to deny, for example when the organization is out of credits or has reached a spend limit.

        - `BetaManagedAgentsWebFetchToolConfig object`

          Configuration for the web_fetch tool.

          - `type: "web_fetch"`

          - `enabled: boolean`

          - `name: "web_fetch"`

          - `permission_policy: BetaManagedAgentsAlwaysAllowPolicy or BetaManagedAgentsAlwaysAskPolicy or BetaManagedAgentsAutoPolicy`

            Permission policy for tool execution.

            - `BetaManagedAgentsAlwaysAllowPolicy object`

              Tool calls are automatically approved without user confirmation.

            - `BetaManagedAgentsAlwaysAskPolicy object`

              Tool calls require user confirmation before execution.

            - `BetaManagedAgentsAutoPolicy object`

              The server decides each tool call individually: it judges, from the tool, its input, and the session content so far, whether the call is safe to execute or high-risk, and evaluates it to allow when judged safe and to deny when judged high-risk. A call the server cannot reach a judgement on evaluates to ask, or for some causes to deny, for example when the organization is out of credits or has reached a spend limit.

          - `url_sources: BetaManagedAgentsWebFetchURLSources or null`

            Which sources contribute URLs the tool may fetch, always in the object form. Null when not set, which allows every source.

            - `client_tool_results: BetaManagedAgentsWebFetchURLSourceToolFilter or null`

              Which custom tools' results contribute URLs that may be fetched. Null when not set, which allows every custom tool's results.

              - `BetaManagedAgentsWebFetchURLSourceAll object`

                Every URL from this source may be fetched. This is the default.

                - `type: "all"`

              - `BetaManagedAgentsWebFetchURLSourceNone object`

                This source contributes no URLs that may be fetched.

                - `type: "none"`

              - `BetaManagedAgentsWebFetchURLSourceOnly object`

                Only the named tools' results contribute URLs that may be fetched.

                - `type: "only"`

                - `tools: array of BetaManagedAgentsWebFetchURLSourceToolReference`

                  The tools whose results contribute. Between 1 and 128 entries, each with a different name. An empty list is rejected; use "none" to allow no tool's results.

                  - `type: "tool_reference"`

                    Must be "tool_reference".

                  - `name: string`

                    Name of the tool. Compared exactly, so upper and lower case letters are different.

                    minLength: 1, maxLength: 128

              - `BetaManagedAgentsWebFetchURLSourceExcept object`

                Every tool's results contribute URLs that may be fetched, except the named tools' results.

                - `type: "except"`

                - `tools: array of BetaManagedAgentsWebFetchURLSourceToolReference`

                  The tools whose results do not contribute. Between 1 and 128 entries, each with a different name. An empty list is rejected; use "all" to leave out no tool's results.

                  - `type: "tool_reference"`

                    Must be "tool_reference".

                  - `name: string`

                    Name of the tool. Compared exactly, so upper and lower case letters are different.

                    minLength: 1, maxLength: 128

            - `server_tool_results: BetaManagedAgentsWebFetchURLSourceToolFilter or null`

              Which of the web_search and web_fetch tools' results contribute URLs that may be fetched. Null when not set, which allows both.

            - `user_input: BetaManagedAgentsWebFetchURLSourceUserInput or null`

              Whether URLs in the text of user messages may be fetched. Null when not set, which allows them.

              - `BetaManagedAgentsWebFetchURLSourceAll object`

                Every URL from this source may be fetched. This is the default.

              - `BetaManagedAgentsWebFetchURLSourceNone object`

                This source contributes no URLs that may be fetched.

          - `allowed_domains: optional array of string`

          - `blocked_domains: optional array of string`

          - `max_content_tokens: optional number or null`

            format: int32

        - `BetaManagedAgentsWebSearchToolConfig object`

          Configuration for the web_search tool.

          - `type: "web_search"`

          - `enabled: boolean`

          - `name: "web_search"`

          - `permission_policy: BetaManagedAgentsAlwaysAllowPolicy or BetaManagedAgentsAlwaysAskPolicy or BetaManagedAgentsAutoPolicy`

            Permission policy for tool execution.

            - `BetaManagedAgentsAlwaysAllowPolicy object`

              Tool calls are automatically approved without user confirmation.

            - `BetaManagedAgentsAlwaysAskPolicy object`

              Tool calls require user confirmation before execution.

            - `BetaManagedAgentsAutoPolicy object`

              The server decides each tool call individually: it judges, from the tool, its input, and the session content so far, whether the call is safe to execute or high-risk, and evaluates it to allow when judged safe and to deny when judged high-risk. A call the server cannot reach a judgement on evaluates to ask, or for some causes to deny, for example when the organization is out of credits or has reached a spend limit.

          - `allowed_domains: optional array of string`

          - `blocked_domains: optional array of string`

          - `user_location: optional BetaManagedAgentsUserLocation or null`

            Approximate user location for search result localization.

            - `type: "approximate"`

              Location precision. Only "approximate" is supported.

            - `city: optional string or null`

              City name.

              minLength: 1, maxLength: 255

            - `country: optional string or null`

              Two-letter ISO 3166-1 country code, uppercase.

              pattern: ^[A-Z]{2}$

            - `region: optional string or null`

              Region or state name.

              minLength: 1, maxLength: 255

            - `timezone: optional string or null`

              IANA timezone identifier, e.g. "America/Los_Angeles".

              minLength: 1, maxLength: 255

      - `default_config: BetaManagedAgentsAgentToolsetDefaultConfig`

        Resolved default configuration for agent tools.

        - `enabled: boolean`

        - `permission_policy: BetaManagedAgentsAlwaysAllowPolicy or BetaManagedAgentsAlwaysAskPolicy or BetaManagedAgentsAutoPolicy`

          Permission policy for tool execution.

          - `BetaManagedAgentsAlwaysAllowPolicy object`

            Tool calls are automatically approved without user confirmation.

          - `BetaManagedAgentsAlwaysAskPolicy object`

            Tool calls require user confirmation before execution.

          - `BetaManagedAgentsAutoPolicy object`

            The server decides each tool call individually: it judges, from the tool, its input, and the session content so far, whether the call is safe to execute or high-risk, and evaluates it to allow when judged safe and to deny when judged high-risk. A call the server cannot reach a judgement on evaluates to ask, or for some causes to deny, for example when the organization is out of credits or has reached a spend limit.

    - `BetaManagedAgentsMCPToolset object`

      - `type: "mcp_toolset"`

      - `configs: array of BetaManagedAgentsMCPToolConfig`

        - `enabled: boolean`

        - `name: string`

        - `permission_policy: BetaManagedAgentsAlwaysAllowPolicy or BetaManagedAgentsAlwaysAskPolicy or BetaManagedAgentsAutoPolicy`

          Permission policy for tool execution.

          - `BetaManagedAgentsAlwaysAllowPolicy object`

            Tool calls are automatically approved without user confirmation.

          - `BetaManagedAgentsAlwaysAskPolicy object`

            Tool calls require user confirmation before execution.

          - `BetaManagedAgentsAutoPolicy object`

            The server decides each tool call individually: it judges, from the tool, its input, and the session content so far, whether the call is safe to execute or high-risk, and evaluates it to allow when judged safe and to deny when judged high-risk. A call the server cannot reach a judgement on evaluates to ask, or for some causes to deny, for example when the organization is out of credits or has reached a spend limit.

      - `default_config: BetaManagedAgentsMCPToolsetDefaultConfig`

        Resolved default configuration for all tools from an MCP server.

        - `enabled: boolean`

        - `permission_policy: BetaManagedAgentsAlwaysAllowPolicy or BetaManagedAgentsAlwaysAskPolicy or BetaManagedAgentsAutoPolicy`

          Permission policy for tool execution.

          - `BetaManagedAgentsAlwaysAllowPolicy object`

            Tool calls are automatically approved without user confirmation.

          - `BetaManagedAgentsAlwaysAskPolicy object`

            Tool calls require user confirmation before execution.

          - `BetaManagedAgentsAutoPolicy object`

            The server decides each tool call individually: it judges, from the tool, its input, and the session content so far, whether the call is safe to execute or high-risk, and evaluates it to allow when judged safe and to deny when judged high-risk. A call the server cannot reach a judgement on evaluates to ask, or for some causes to deny, for example when the organization is out of credits or has reached a spend limit.

      - `mcp_server_name: string`

    - `BetaManagedAgentsCustomTool object`

      A custom tool as returned in API responses.

      - `type: "custom"`

      - `description: string`

      - `input_schema: BetaManagedAgentsCustomToolInputSchema`

        JSON Schema for custom tool input parameters.

        - `type: "object"`

        - `properties: optional map[unknown] or null`

        - `required: optional array of string or null`

      - `name: string`

      - `permission_policy: optional BetaManagedAgentsAlwaysAllowPolicy or BetaManagedAgentsAlwaysAskPolicy or BetaManagedAgentsAutoPolicy`

        Permission policy for this tool. Can be absent when none was set, which means always_allow.

        - `BetaManagedAgentsAlwaysAllowPolicy object`

          Tool calls are automatically approved without user confirmation.

        - `BetaManagedAgentsAlwaysAskPolicy object`

          Tool calls require user confirmation before execution.

        - `BetaManagedAgentsAutoPolicy object`

          The server decides each tool call individually: it judges, from the tool, its input, and the session content so far, whether the call is safe to execute or high-risk, and evaluates it to allow when judged safe and to deny when judged high-risk. A call the server cannot reach a judgement on evaluates to ask, or for some causes to deny, for example when the organization is out of credits or has reached a spend limit.

  - `updated_at: string`

    A timestamp in RFC 3339 format

    format: date-time

  - `version: number`

    The agent's current version. Starts at 1 and increments when the agent is modified.

    format: int32

### Example

```bash
curl https://api.anthropic.com/v1/agents/$AGENT_ID \
    -H 'Content-Type: application/json' \
    -H 'anthropic-version: 2026-10-21' \
    -H 'anthropic-beta: managed-agents-2026-04-01' \
    -H "Authorization: Bearer $ANTHROPIC_API_KEY" \
    -d '{
          "description": "updated",
          "system": "You are a general-purpose agent that can research, write code, run commands, and use connected tools to complete the user'\''s task end to end.",
          "version": 1
        }'
```

#### Response (200)

```json
{
  "id": "agent_011CZkYpogX7uDKUyvBTophP",
  "archived_at": null,
  "created_at": "2026-03-15T10:00:00Z",
  "description": "A general-purpose starter agent.",
  "execution_identity": {
    "type": "service_account"
  },
  "mcp_servers": [
    {
      "name": "example-mcp",
      "type": "url",
      "url": "https://example-server.modelcontextprotocol.io/sse"
    }
  ],
  "metadata": {
    "foo": "bar"
  },
  "model": {
    "id": "claude-opus-5-5",
    "effort": {
      "type": "low"
    },
    "inference_geo": "inference_geo",
    "speed": "standard"
  },
  "multiagent": null,
  "name": "My First Agent",
  "skills": [
    {
      "skill_id": "xlsx",
      "type": "anthropic",
      "version": "1"
    },
    {
      "skill_id": "skill_011CZkZFNu9hAbo3jZPRgTmx",
      "type": "custom",
      "version": "2"
    }
  ],
  "system": "You are a general-purpose agent that can research, write code, run commands, and use connected tools to complete the user's task end to end.",
  "tools": [
    {
      "configs": [],
      "default_config": {
        "enabled": true,
        "permission_policy": {
          "type": "always_ask"
        }
      },
      "type": "agent_toolset_20260401"
    }
  ],
  "type": "agent",
  "updated_at": "2026-03-15T10:00:00Z",
  "version": 1
}
```

### Example (Claude Platform on AWS)

```bash
curl https://aws-external-anthropic.$AWS_REGION.api.aws/v1/agents/$AGENT_ID \
    -H 'Content-Type: application/json' \
    -H 'anthropic-version: 2026-10-21' \
    -H 'anthropic-beta: managed-agents-2026-04-01' \
    --aws-sigv4 "aws:amz:$AWS_REGION:aws-external-anthropic" \
    --user "$AWS_ACCESS_KEY_ID:$AWS_SECRET_ACCESS_KEY" \
    -H "x-amz-security-token: $AWS_SESSION_TOKEN" \
    -H "anthropic-workspace-id: $ANTHROPIC_AWS_WORKSPACE_ID" \
    -d '{
          "description": "updated",
          "system": "You are a general-purpose agent that can research, write code, run commands, and use connected tools to complete the user'\''s task end to end.",
          "version": 1
        }'
```

### Example (Google Cloud, Anthropic managed)

```bash
curl https://claude.googleapis.com/v1/projects/$ANTHROPIC_GOOGLE_CLOUD_PROJECT/locations/global/workspaces/$ANTHROPIC_GOOGLE_CLOUD_WORKSPACE_ID/invoke/v1/agents/$AGENT_ID \
    -H 'Content-Type: application/json' \
    -H 'anthropic-version: 2026-10-21' \
    -H 'anthropic-beta: managed-agents-2026-04-01' \
    -H "Authorization: Bearer $(gcloud auth application-default print-access-token)" \
    -d '{
          "description": "updated",
          "system": "You are a general-purpose agent that can research, write code, run commands, and use connected tools to complete the user'\''s task end to end.",
          "version": 1
        }'
```

## Archive Agent

**POST** `/v1/agents/{agent_id}/archive`

Archive Agent

### Path parameters

- `agent_id: string`

  Unique identifier of the agent to archive.

### Headers

- `"anthropic-version": optional string`

  The version of the Claude API you want to use.

  Read more about versioning and our version history [here](https://platform.claude.com/docs/en/api/versioning?sdk=http).

- `"anthropic-beta": optional array of AnthropicBeta`

  This endpoint is in beta: requests must send `managed-agents-2026-04-01` in this header.

  - `string`

  - `"computer-use-2024-10-22"`

  - `"computer-use-2025-01-24"`

  - `"output-128k-2025-02-19"`

  - `"mcp-client-2025-04-04"`

  - `"mcp-client-2025-11-20"`

  - `"dev-full-thinking-2025-05-14"`

  - `"interleaved-thinking-2025-05-14"`

  - `"code-execution-2025-05-22"`

  - `"context-1m-2025-08-07"`

  - `"context-management-2025-06-27"`

  - `"model-context-window-exceeded-2025-08-26"`

  - `"fast-mode-2026-02-01"`

  - `"output-300k-2026-03-24"`

  - `"user-profiles-2026-03-24"`

  - `"user-profiles-2026-08-18"`

  - `"user-profiles-2026-09-04"`

  - `"advisor-tool-2026-03-01"`

  - `"managed-agents-2026-04-01"`

  - `"dreaming-2026-04-21"`

  - `"thinking-token-count-2026-05-13"`

  - `"server-side-fallback-2026-06-01"`

  - `"server-side-fallback-2026-07-01"`

  - `"fallback-credit-2026-06-01"`

  - `"fallback-credit-2026-07-01"`

  - `"agent-memory-2026-07-22"`

  - `"mid-conversation-tool-changes-2026-07-01"`

  - `"compact-2026-01-12"`

  - `"computer-use-2025-11-24"`

  - `"mcp-tunnels-2026-06-22"`

  - `"structured-outputs-2025-11-13"`

  - `"task-budgets-2026-03-13"`

  - `"thinking-display-updates-2026-08-18"`

  - `"mid-conversation-output-config-2026-07-01"`

  - `"thinking-binding-controls-2026-08-01"`

  - `"mid-conversation-system-clear-at-2026-08-21"`

  - `"compact-2026-09-04"`

  - `"inline-tools-2026-09-15"`

  - `"mcp-client-2026-09-15"`

  - `"ce-plugins-2026-09-01"`

  - `"spend-limit-reads-2026-09-26"`

  - `"telemetry-destinations-2026-08-11"`

  - `"webhooks-2026-10-07"`

  - `"admin-user-sign-out-2026-10-08"`

  - `"message-threads-2026-08-12"`

  - `"analytics-usage-cost-2026-08-24"`

  - `"experimental-claude-tag-2026-10-21"`

  - `"admin-ip-allowlist-2026-10-22"`

  - `"ce-claude-code-managed-settings-2026-10-06"`

  - `"ce-connectors-2026-09-16"`

  - `"ce-project-tags-2026-10-09"`

  - `"efs-2026-10-01"`

  - `"google-managed-data-controls-2026-09-01"`

  - `"mcp-client-2026-11-21"`

  - `"platform-efs-attestation-2026-11-05"`

  - `"resumption-2026-10-08"`

  - `"thinking-display-titles-2026-12-01"`

  - `"user-profiles-billing-2026-10-01"`

- `"anthropic-workspace-id": optional string`

  Optional header to select the Workspace for this request. The value is a Workspace ID (for example, `wrkspc_011CZkZaBF1tNoB5wlCeusgy`).

  Only needed for credentials that can act on more than one Workspace. A credential that belongs to a specific Workspace may omit it; if sent, it must match that Workspace.

### Returns

- `BetaManagedAgentsAgent object`

  A Managed Agents `agent`.

  - `type: "agent"`

  - `id: string`

  - `archived_at: string or null`

    When the agent was archived. Null if not archived.

    format: date-time

  - `created_at: string`

    A timestamp in RFC 3339 format

    format: date-time

  - `description: string or null`

  - `execution_identity: BetaManagedAgentsExecutionIdentity`

    Execution principal for runs of this agent. Always present; `{"type": "service_account"}` when runs carry no customer-named principal.

    - `BetaManagedAgentsAWSRoleExecutionIdentity object`

      An AWS IAM role principal as returned in API responses.

      - `type: "aws_role"`

      - `role_arn: string`

        The IAM role's ARN.

    - `BetaManagedAgentsServiceAccountExecutionIdentity object`

      The Anthropic-managed service account as returned in API responses.

      - `type: "service_account"`

  - `mcp_servers: array of BetaManagedAgentsMCPServerURLDefinition`

    - `type: "url"`

    - `name: string`

    - `url: string`

  - `metadata: map[string]`

  - `model: BetaManagedAgentsModelConfig`

    Model identifier and configuration.

    - `id: BetaManagedAgentsModel`

      The model that will power your agent.

      See [models](https://docs.anthropic.com/en/docs/models-overview) for additional details and options.

      - `"claude-opus-5-6"`

        Powerful intelligence for coding, knowledge work, and long-running agents

      - `"claude-sonnet-5-6"`

        Efficient model for coding and agents

      - `"claude-fable-5-2"`

        Built for the most ambitious work in coding, enterprise workflows, and the sciences

      - `"claude-haiku-5-5"`

        Fastest model for high-volume, real-time tasks

      - `"claude-sonnet-5-5"`

        Efficient model for coding and agents

      - `"claude-opus-5-5"`

        Powerful intelligence for coding, knowledge work, and long-running agents

      - `"claude-fable-5-1"`

        Frontier intelligence for ambitious tasks across coding, scientific discovery, and enterprise workflows

      - `"claude-sonnet-5"`

        Efficient model for coding and agents

      - `"claude-fable-5"`

        Next generation of intelligence for the hardest knowledge work and coding problems

      - `"claude-opus-5"`

        Powerful intelligence for long-running agents and coding

      - `"claude-opus-4-8"`

        Powerful intelligence for long-running agents and coding

      - `"claude-opus-4-7"`

        Powerful intelligence for long-running agents and coding

      - `"claude-opus-4-6"`

        Powerful intelligence for long-running agents and coding

      - `"claude-sonnet-4-6"`

        Best combination of speed and intelligence

      - `"claude-haiku-4-5"`

      - `"claude-haiku-4-5-20251001"`

      - `"claude-opus-4-5"`

        **Deprecated**: Will reach end-of-life on January 22, 2027. Please migrate to claude-opus-5-5. Visit https://docs.anthropic.com/en/docs/resources/model-deprecations for more information.

        Powerful intelligence for long-running agents and coding

      - `"claude-opus-4-5-20251101"`

        **Deprecated**: Will reach end-of-life on January 22, 2027. Please migrate to claude-opus-5-5. Visit https://docs.anthropic.com/en/docs/resources/model-deprecations for more information.

        Powerful intelligence for long-running agents and coding

      - `string`

    - `effort: optional BetaManagedAgentsEffortLow or BetaManagedAgentsEffortMedium or BetaManagedAgentsEffortHigh or 2 more`

      How hard Claude works on each inference call. One of `low`, `medium`, `high`, `xhigh`, `max`. Always present; resolved to the per-model default at save time when not supplied.

      - `BetaManagedAgentsEffortLow object`

        Low effort. Favors latency over reasoning depth.

        - `type: "low"`

      - `BetaManagedAgentsEffortMedium object`

        Medium effort. Balances latency and reasoning depth.

        - `type: "medium"`

      - `BetaManagedAgentsEffortHigh object`

        High effort. Favors reasoning depth.

        - `type: "high"`

      - `BetaManagedAgentsEffortXHigh object`

        Extra-high effort. Not all models accept this level.

        - `type: "xhigh"`

      - `BetaManagedAgentsEffortMax object`

        Maximum effort. Favors reasoning depth over latency.

        - `type: "max"`

    - `inference_geo: optional string`

      Geographic region for model inference. When unset, requests fall through to the workspace's default_inference_geo.

    - `speed: optional "standard" or "fast"`

      Inference speed mode. `fast` provides significantly faster output token generation at premium pricing. Defaults to `standard`. Not all models support `fast`; invalid combinations are rejected at create time.

      - `"standard"`

      - `"fast"`

  - `multiagent: BetaManagedAgentsMultiagent or null`

    Multiagent orchestration configuration. Null when the agent is single-threaded.

    - `BetaManagedAgentsMultiagentCoordinator object`

      Resolved coordinator topology with a concrete agent roster.

      - `type: "coordinator"`

      - `agents: array of BetaManagedAgentsAgentReference or BetaManagedAgentsAdvisor`

        Agents the coordinator may spawn as session threads, each resolved to a specific version.

        - `BetaManagedAgentsAgentReference object`

          A resolved agent reference with a concrete version.

          - `type: "agent"`

          - `id: string`

          - `version: number`

            format: int32

        - `BetaManagedAgentsAdvisor object`

          Platform advisor roster entry: a model the session's primary thread may consult mid-turn.

          - `type: "advisor"`

          - `model: string`

            The advisor model id.

    - `BetaManagedAgentsMultiagent20261001 object`

      Resolved multiagent configuration with three members, each enabled or disabled on its own.

      - `type: "multiagent_20261001"`

      - `advisor: BetaManagedAgentsMultiagentAdvisor`

        Whether the session's primary thread can consult an advisor model.

        - `BetaManagedAgentsMultiagentAdvisorEnabled object`

          The session's primary thread can consult `model` mid-turn.

          - `type: "enabled"`

          - `model: string`

            The advisor model id.

        - `BetaManagedAgentsMultiagentAdvisorDisabled object`

          The agent has no advisor.

          - `type: "disabled"`

      - `subagents: BetaManagedAgentsMultiagentSubagents`

        Whether the agent can spawn session threads.

        - `BetaManagedAgentsMultiagentSubagentsEnabled object`

          The agent can spawn session threads.

          - `type: "enabled"`

          - `inline_agents: BetaManagedAgentsMultiagentInlineAgents`

            Whether the agent can define inline agents, which are not saved, when it spawns session threads.

            - `BetaManagedAgentsMultiagentInlineAgentsEnabled object`

              The agent can define inline agents.

              - `type: "enabled"`

            - `BetaManagedAgentsMultiagentInlineAgentsDisabled object`

              The agent cannot define inline agents.

              - `type: "disabled"`

          - `predefined_agents: array of BetaManagedAgentsAgentReference`

            Predefined agents, which are saved agents that this agent can spawn as session threads, each resolved to a specific version.

            - `type: "agent"`

            - `id: string`

            - `version: number`

              format: int32

        - `BetaManagedAgentsMultiagentSubagentsDisabled object`

          The agent cannot spawn session threads.

          - `type: "disabled"`

      - `workflows: BetaManagedAgentsMultiagentWorkflows`

        Whether the agent can start workflow runs.

        - `BetaManagedAgentsMultiagentWorkflowsEnabled object`

          The agent can start workflow runs.

          - `type: "enabled"`

          - `inline_agents: BetaManagedAgentsMultiagentInlineAgents`

            Whether a run's plan can define inline agents, which are not saved.

          - `predefined_agents: array of BetaManagedAgentsAgentReference`

            Predefined agents, which are saved agents that a run's plan can use, each resolved to a specific version.

            - `type: "agent"`

            - `id: string`

            - `version: number`

              format: int32

        - `BetaManagedAgentsMultiagentWorkflowsDisabled object`

          The agent cannot start workflow runs.

          - `type: "disabled"`

  - `name: string`

  - `skills: array of BetaManagedAgentsAnthropicSkill or BetaManagedAgentsCustomSkill`

    - `BetaManagedAgentsAnthropicSkill object`

      A resolved Anthropic-managed skill.

      - `type: "anthropic"`

      - `skill_id: string`

      - `version: string`

    - `BetaManagedAgentsCustomSkill object`

      A resolved user-created custom skill.

      - `type: "custom"`

      - `skill_id: string`

      - `version: string`

  - `system: string or null`

  - `tools: array of BetaManagedAgentsAgentToolset20260401 or BetaManagedAgentsMCPToolset or BetaManagedAgentsCustomTool`

    - `BetaManagedAgentsAgentToolset20260401 object`

      - `type: "agent_toolset_20260401"`

      - `configs: array of BetaManagedAgentsAgentToolConfig`

        - `BetaManagedAgentsBashToolConfig object`

          Configuration for the bash tool.

          - `type: "bash"`

          - `enabled: boolean`

          - `name: "bash"`

          - `permission_policy: BetaManagedAgentsAlwaysAllowPolicy or BetaManagedAgentsAlwaysAskPolicy or BetaManagedAgentsAutoPolicy`

            Permission policy for tool execution.

            - `BetaManagedAgentsAlwaysAllowPolicy object`

              Tool calls are automatically approved without user confirmation.

              - `type: "always_allow"`

            - `BetaManagedAgentsAlwaysAskPolicy object`

              Tool calls require user confirmation before execution.

              - `type: "always_ask"`

            - `BetaManagedAgentsAutoPolicy object`

              The server decides each tool call individually: it judges, from the tool, its input, and the session content so far, whether the call is safe to execute or high-risk, and evaluates it to allow when judged safe and to deny when judged high-risk. A call the server cannot reach a judgement on evaluates to ask, or for some causes to deny, for example when the organization is out of credits or has reached a spend limit.

              - `type: "auto"`

        - `BetaManagedAgentsEditToolConfig object`

          Configuration for the edit tool.

          - `type: "edit"`

          - `enabled: boolean`

          - `name: "edit"`

          - `permission_policy: BetaManagedAgentsAlwaysAllowPolicy or BetaManagedAgentsAlwaysAskPolicy or BetaManagedAgentsAutoPolicy`

            Permission policy for tool execution.

            - `BetaManagedAgentsAlwaysAllowPolicy object`

              Tool calls are automatically approved without user confirmation.

            - `BetaManagedAgentsAlwaysAskPolicy object`

              Tool calls require user confirmation before execution.

            - `BetaManagedAgentsAutoPolicy object`

              The server decides each tool call individually: it judges, from the tool, its input, and the session content so far, whether the call is safe to execute or high-risk, and evaluates it to allow when judged safe and to deny when judged high-risk. A call the server cannot reach a judgement on evaluates to ask, or for some causes to deny, for example when the organization is out of credits or has reached a spend limit.

        - `BetaManagedAgentsReadToolConfig object`

          Configuration for the read tool.

          - `type: "read"`

          - `enabled: boolean`

          - `name: "read"`

          - `permission_policy: BetaManagedAgentsAlwaysAllowPolicy or BetaManagedAgentsAlwaysAskPolicy or BetaManagedAgentsAutoPolicy`

            Permission policy for tool execution.

            - `BetaManagedAgentsAlwaysAllowPolicy object`

              Tool calls are automatically approved without user confirmation.

            - `BetaManagedAgentsAlwaysAskPolicy object`

              Tool calls require user confirmation before execution.

            - `BetaManagedAgentsAutoPolicy object`

              The server decides each tool call individually: it judges, from the tool, its input, and the session content so far, whether the call is safe to execute or high-risk, and evaluates it to allow when judged safe and to deny when judged high-risk. A call the server cannot reach a judgement on evaluates to ask, or for some causes to deny, for example when the organization is out of credits or has reached a spend limit.

        - `BetaManagedAgentsWriteToolConfig object`

          Configuration for the write tool.

          - `type: "write"`

          - `enabled: boolean`

          - `name: "write"`

          - `permission_policy: BetaManagedAgentsAlwaysAllowPolicy or BetaManagedAgentsAlwaysAskPolicy or BetaManagedAgentsAutoPolicy`

            Permission policy for tool execution.

            - `BetaManagedAgentsAlwaysAllowPolicy object`

              Tool calls are automatically approved without user confirmation.

            - `BetaManagedAgentsAlwaysAskPolicy object`

              Tool calls require user confirmation before execution.

            - `BetaManagedAgentsAutoPolicy object`

              The server decides each tool call individually: it judges, from the tool, its input, and the session content so far, whether the call is safe to execute or high-risk, and evaluates it to allow when judged safe and to deny when judged high-risk. A call the server cannot reach a judgement on evaluates to ask, or for some causes to deny, for example when the organization is out of credits or has reached a spend limit.

        - `BetaManagedAgentsGlobToolConfig object`

          Configuration for the glob tool.

          - `type: "glob"`

          - `enabled: boolean`

          - `name: "glob"`

          - `permission_policy: BetaManagedAgentsAlwaysAllowPolicy or BetaManagedAgentsAlwaysAskPolicy or BetaManagedAgentsAutoPolicy`

            Permission policy for tool execution.

            - `BetaManagedAgentsAlwaysAllowPolicy object`

              Tool calls are automatically approved without user confirmation.

            - `BetaManagedAgentsAlwaysAskPolicy object`

              Tool calls require user confirmation before execution.

            - `BetaManagedAgentsAutoPolicy object`

              The server decides each tool call individually: it judges, from the tool, its input, and the session content so far, whether the call is safe to execute or high-risk, and evaluates it to allow when judged safe and to deny when judged high-risk. A call the server cannot reach a judgement on evaluates to ask, or for some causes to deny, for example when the organization is out of credits or has reached a spend limit.

        - `BetaManagedAgentsGrepToolConfig object`

          Configuration for the grep tool.

          - `type: "grep"`

          - `enabled: boolean`

          - `name: "grep"`

          - `permission_policy: BetaManagedAgentsAlwaysAllowPolicy or BetaManagedAgentsAlwaysAskPolicy or BetaManagedAgentsAutoPolicy`

            Permission policy for tool execution.

            - `BetaManagedAgentsAlwaysAllowPolicy object`

              Tool calls are automatically approved without user confirmation.

            - `BetaManagedAgentsAlwaysAskPolicy object`

              Tool calls require user confirmation before execution.

            - `BetaManagedAgentsAutoPolicy object`

              The server decides each tool call individually: it judges, from the tool, its input, and the session content so far, whether the call is safe to execute or high-risk, and evaluates it to allow when judged safe and to deny when judged high-risk. A call the server cannot reach a judgement on evaluates to ask, or for some causes to deny, for example when the organization is out of credits or has reached a spend limit.

        - `BetaManagedAgentsWebFetchToolConfig object`

          Configuration for the web_fetch tool.

          - `type: "web_fetch"`

          - `enabled: boolean`

          - `name: "web_fetch"`

          - `permission_policy: BetaManagedAgentsAlwaysAllowPolicy or BetaManagedAgentsAlwaysAskPolicy or BetaManagedAgentsAutoPolicy`

            Permission policy for tool execution.

            - `BetaManagedAgentsAlwaysAllowPolicy object`

              Tool calls are automatically approved without user confirmation.

            - `BetaManagedAgentsAlwaysAskPolicy object`

              Tool calls require user confirmation before execution.

            - `BetaManagedAgentsAutoPolicy object`

              The server decides each tool call individually: it judges, from the tool, its input, and the session content so far, whether the call is safe to execute or high-risk, and evaluates it to allow when judged safe and to deny when judged high-risk. A call the server cannot reach a judgement on evaluates to ask, or for some causes to deny, for example when the organization is out of credits or has reached a spend limit.

          - `url_sources: BetaManagedAgentsWebFetchURLSources or null`

            Which sources contribute URLs the tool may fetch, always in the object form. Null when not set, which allows every source.

            - `client_tool_results: BetaManagedAgentsWebFetchURLSourceToolFilter or null`

              Which custom tools' results contribute URLs that may be fetched. Null when not set, which allows every custom tool's results.

              - `BetaManagedAgentsWebFetchURLSourceAll object`

                Every URL from this source may be fetched. This is the default.

                - `type: "all"`

              - `BetaManagedAgentsWebFetchURLSourceNone object`

                This source contributes no URLs that may be fetched.

                - `type: "none"`

              - `BetaManagedAgentsWebFetchURLSourceOnly object`

                Only the named tools' results contribute URLs that may be fetched.

                - `type: "only"`

                - `tools: array of BetaManagedAgentsWebFetchURLSourceToolReference`

                  The tools whose results contribute. Between 1 and 128 entries, each with a different name. An empty list is rejected; use "none" to allow no tool's results.

                  - `type: "tool_reference"`

                    Must be "tool_reference".

                  - `name: string`

                    Name of the tool. Compared exactly, so upper and lower case letters are different.

                    minLength: 1, maxLength: 128

              - `BetaManagedAgentsWebFetchURLSourceExcept object`

                Every tool's results contribute URLs that may be fetched, except the named tools' results.

                - `type: "except"`

                - `tools: array of BetaManagedAgentsWebFetchURLSourceToolReference`

                  The tools whose results do not contribute. Between 1 and 128 entries, each with a different name. An empty list is rejected; use "all" to leave out no tool's results.

                  - `type: "tool_reference"`

                    Must be "tool_reference".

                  - `name: string`

                    Name of the tool. Compared exactly, so upper and lower case letters are different.

                    minLength: 1, maxLength: 128

            - `server_tool_results: BetaManagedAgentsWebFetchURLSourceToolFilter or null`

              Which of the web_search and web_fetch tools' results contribute URLs that may be fetched. Null when not set, which allows both.

            - `user_input: BetaManagedAgentsWebFetchURLSourceUserInput or null`

              Whether URLs in the text of user messages may be fetched. Null when not set, which allows them.

              - `BetaManagedAgentsWebFetchURLSourceAll object`

                Every URL from this source may be fetched. This is the default.

              - `BetaManagedAgentsWebFetchURLSourceNone object`

                This source contributes no URLs that may be fetched.

          - `allowed_domains: optional array of string`

          - `blocked_domains: optional array of string`

          - `max_content_tokens: optional number or null`

            format: int32

        - `BetaManagedAgentsWebSearchToolConfig object`

          Configuration for the web_search tool.

          - `type: "web_search"`

          - `enabled: boolean`

          - `name: "web_search"`

          - `permission_policy: BetaManagedAgentsAlwaysAllowPolicy or BetaManagedAgentsAlwaysAskPolicy or BetaManagedAgentsAutoPolicy`

            Permission policy for tool execution.

            - `BetaManagedAgentsAlwaysAllowPolicy object`

              Tool calls are automatically approved without user confirmation.

            - `BetaManagedAgentsAlwaysAskPolicy object`

              Tool calls require user confirmation before execution.

            - `BetaManagedAgentsAutoPolicy object`

              The server decides each tool call individually: it judges, from the tool, its input, and the session content so far, whether the call is safe to execute or high-risk, and evaluates it to allow when judged safe and to deny when judged high-risk. A call the server cannot reach a judgement on evaluates to ask, or for some causes to deny, for example when the organization is out of credits or has reached a spend limit.

          - `allowed_domains: optional array of string`

          - `blocked_domains: optional array of string`

          - `user_location: optional BetaManagedAgentsUserLocation or null`

            Approximate user location for search result localization.

            - `type: "approximate"`

              Location precision. Only "approximate" is supported.

            - `city: optional string or null`

              City name.

              minLength: 1, maxLength: 255

            - `country: optional string or null`

              Two-letter ISO 3166-1 country code, uppercase.

              pattern: ^[A-Z]{2}$

            - `region: optional string or null`

              Region or state name.

              minLength: 1, maxLength: 255

            - `timezone: optional string or null`

              IANA timezone identifier, e.g. "America/Los_Angeles".

              minLength: 1, maxLength: 255

      - `default_config: BetaManagedAgentsAgentToolsetDefaultConfig`

        Resolved default configuration for agent tools.

        - `enabled: boolean`

        - `permission_policy: BetaManagedAgentsAlwaysAllowPolicy or BetaManagedAgentsAlwaysAskPolicy or BetaManagedAgentsAutoPolicy`

          Permission policy for tool execution.

          - `BetaManagedAgentsAlwaysAllowPolicy object`

            Tool calls are automatically approved without user confirmation.

          - `BetaManagedAgentsAlwaysAskPolicy object`

            Tool calls require user confirmation before execution.

          - `BetaManagedAgentsAutoPolicy object`

            The server decides each tool call individually: it judges, from the tool, its input, and the session content so far, whether the call is safe to execute or high-risk, and evaluates it to allow when judged safe and to deny when judged high-risk. A call the server cannot reach a judgement on evaluates to ask, or for some causes to deny, for example when the organization is out of credits or has reached a spend limit.

    - `BetaManagedAgentsMCPToolset object`

      - `type: "mcp_toolset"`

      - `configs: array of BetaManagedAgentsMCPToolConfig`

        - `enabled: boolean`

        - `name: string`

        - `permission_policy: BetaManagedAgentsAlwaysAllowPolicy or BetaManagedAgentsAlwaysAskPolicy or BetaManagedAgentsAutoPolicy`

          Permission policy for tool execution.

          - `BetaManagedAgentsAlwaysAllowPolicy object`

            Tool calls are automatically approved without user confirmation.

          - `BetaManagedAgentsAlwaysAskPolicy object`

            Tool calls require user confirmation before execution.

          - `BetaManagedAgentsAutoPolicy object`

            The server decides each tool call individually: it judges, from the tool, its input, and the session content so far, whether the call is safe to execute or high-risk, and evaluates it to allow when judged safe and to deny when judged high-risk. A call the server cannot reach a judgement on evaluates to ask, or for some causes to deny, for example when the organization is out of credits or has reached a spend limit.

      - `default_config: BetaManagedAgentsMCPToolsetDefaultConfig`

        Resolved default configuration for all tools from an MCP server.

        - `enabled: boolean`

        - `permission_policy: BetaManagedAgentsAlwaysAllowPolicy or BetaManagedAgentsAlwaysAskPolicy or BetaManagedAgentsAutoPolicy`

          Permission policy for tool execution.

          - `BetaManagedAgentsAlwaysAllowPolicy object`

            Tool calls are automatically approved without user confirmation.

          - `BetaManagedAgentsAlwaysAskPolicy object`

            Tool calls require user confirmation before execution.

          - `BetaManagedAgentsAutoPolicy object`

            The server decides each tool call individually: it judges, from the tool, its input, and the session content so far, whether the call is safe to execute or high-risk, and evaluates it to allow when judged safe and to deny when judged high-risk. A call the server cannot reach a judgement on evaluates to ask, or for some causes to deny, for example when the organization is out of credits or has reached a spend limit.

      - `mcp_server_name: string`

    - `BetaManagedAgentsCustomTool object`

      A custom tool as returned in API responses.

      - `type: "custom"`

      - `description: string`

      - `input_schema: BetaManagedAgentsCustomToolInputSchema`

        JSON Schema for custom tool input parameters.

        - `type: "object"`

        - `properties: optional map[unknown] or null`

        - `required: optional array of string or null`

      - `name: string`

      - `permission_policy: optional BetaManagedAgentsAlwaysAllowPolicy or BetaManagedAgentsAlwaysAskPolicy or BetaManagedAgentsAutoPolicy`

        Permission policy for this tool. Can be absent when none was set, which means always_allow.

        - `BetaManagedAgentsAlwaysAllowPolicy object`

          Tool calls are automatically approved without user confirmation.

        - `BetaManagedAgentsAlwaysAskPolicy object`

          Tool calls require user confirmation before execution.

        - `BetaManagedAgentsAutoPolicy object`

          The server decides each tool call individually: it judges, from the tool, its input, and the session content so far, whether the call is safe to execute or high-risk, and evaluates it to allow when judged safe and to deny when judged high-risk. A call the server cannot reach a judgement on evaluates to ask, or for some causes to deny, for example when the organization is out of credits or has reached a spend limit.

  - `updated_at: string`

    A timestamp in RFC 3339 format

    format: date-time

  - `version: number`

    The agent's current version. Starts at 1 and increments when the agent is modified.

    format: int32

### Example

```bash
curl https://api.anthropic.com/v1/agents/$AGENT_ID/archive \
    -X POST \
    -H 'Content-Length: 0' \
    -H 'anthropic-version: 2026-10-21' \
    -H 'anthropic-beta: managed-agents-2026-04-01' \
    -H "Authorization: Bearer $ANTHROPIC_API_KEY"
```

#### Response (200)

```json
{
  "id": "agent_011CZkYpogX7uDKUyvBTophP",
  "archived_at": null,
  "created_at": "2026-03-15T10:00:00Z",
  "description": "A general-purpose starter agent.",
  "execution_identity": {
    "type": "service_account"
  },
  "mcp_servers": [
    {
      "name": "example-mcp",
      "type": "url",
      "url": "https://example-server.modelcontextprotocol.io/sse"
    }
  ],
  "metadata": {
    "foo": "bar"
  },
  "model": {
    "id": "claude-opus-5-5",
    "effort": {
      "type": "low"
    },
    "inference_geo": "inference_geo",
    "speed": "standard"
  },
  "multiagent": null,
  "name": "My First Agent",
  "skills": [
    {
      "skill_id": "xlsx",
      "type": "anthropic",
      "version": "1"
    },
    {
      "skill_id": "skill_011CZkZFNu9hAbo3jZPRgTmx",
      "type": "custom",
      "version": "2"
    }
  ],
  "system": "You are a general-purpose agent that can research, write code, run commands, and use connected tools to complete the user's task end to end.",
  "tools": [
    {
      "configs": [],
      "default_config": {
        "enabled": true,
        "permission_policy": {
          "type": "always_ask"
        }
      },
      "type": "agent_toolset_20260401"
    }
  ],
  "type": "agent",
  "updated_at": "2026-03-15T10:00:00Z",
  "version": 1
}
```

### Example (Claude Platform on AWS)

```bash
curl https://aws-external-anthropic.$AWS_REGION.api.aws/v1/agents/$AGENT_ID/archive \
    -X POST \
    -H 'anthropic-version: 2026-10-21' \
    -H 'anthropic-beta: managed-agents-2026-04-01' \
    --aws-sigv4 "aws:amz:$AWS_REGION:aws-external-anthropic" \
    --user "$AWS_ACCESS_KEY_ID:$AWS_SECRET_ACCESS_KEY" \
    -H "x-amz-security-token: $AWS_SESSION_TOKEN" \
    -H "anthropic-workspace-id: $ANTHROPIC_AWS_WORKSPACE_ID"
```

### Example (Google Cloud, Anthropic managed)

```bash
curl https://claude.googleapis.com/v1/projects/$ANTHROPIC_GOOGLE_CLOUD_PROJECT/locations/global/workspaces/$ANTHROPIC_GOOGLE_CLOUD_WORKSPACE_ID/invoke/v1/agents/$AGENT_ID/archive \
    -X POST \
    -H 'Content-Length: 0' \
    -H 'anthropic-version: 2026-10-21' \
    -H 'anthropic-beta: managed-agents-2026-04-01' \
    -H "Authorization: Bearer $(gcloud auth application-default print-access-token)"
```

## Domain types

### Beta Managed Agents Advisor

- `BetaManagedAgentsAdvisor object`

  Platform advisor roster entry: a model the session's primary thread may consult mid-turn.

  - `type: "advisor"`

  - `model: string`

    The advisor model id.

### Beta Managed Agents Agent

- `BetaManagedAgentsAgent object`

  A Managed Agents `agent`.

  - `type: "agent"`

  - `id: string`

  - `archived_at: string or null`

    When the agent was archived. Null if not archived.

    format: date-time

  - `created_at: string`

    A timestamp in RFC 3339 format

    format: date-time

  - `description: string or null`

  - `execution_identity: BetaManagedAgentsExecutionIdentity`

    Execution principal for runs of this agent. Always present; `{"type": "service_account"}` when runs carry no customer-named principal.

    - `BetaManagedAgentsAWSRoleExecutionIdentity object`

      An AWS IAM role principal as returned in API responses.

      - `type: "aws_role"`

      - `role_arn: string`

        The IAM role's ARN.

    - `BetaManagedAgentsServiceAccountExecutionIdentity object`

      The Anthropic-managed service account as returned in API responses.

      - `type: "service_account"`

  - `mcp_servers: array of BetaManagedAgentsMCPServerURLDefinition`

    - `type: "url"`

    - `name: string`

    - `url: string`

  - `metadata: map[string]`

  - `model: BetaManagedAgentsModelConfig`

    Model identifier and configuration.

    - `id: BetaManagedAgentsModel`

      The model that will power your agent.

      See [models](https://docs.anthropic.com/en/docs/models-overview) for additional details and options.

      - `"claude-opus-5-6"`

        Powerful intelligence for coding, knowledge work, and long-running agents

      - `"claude-sonnet-5-6"`

        Efficient model for coding and agents

      - `"claude-fable-5-2"`

        Built for the most ambitious work in coding, enterprise workflows, and the sciences

      - `"claude-haiku-5-5"`

        Fastest model for high-volume, real-time tasks

      - `"claude-sonnet-5-5"`

        Efficient model for coding and agents

      - `"claude-opus-5-5"`

        Powerful intelligence for coding, knowledge work, and long-running agents

      - `"claude-fable-5-1"`

        Frontier intelligence for ambitious tasks across coding, scientific discovery, and enterprise workflows

      - `"claude-sonnet-5"`

        Efficient model for coding and agents

      - `"claude-fable-5"`

        Next generation of intelligence for the hardest knowledge work and coding problems

      - `"claude-opus-5"`

        Powerful intelligence for long-running agents and coding

      - `"claude-opus-4-8"`

        Powerful intelligence for long-running agents and coding

      - `"claude-opus-4-7"`

        Powerful intelligence for long-running agents and coding

      - `"claude-opus-4-6"`

        Powerful intelligence for long-running agents and coding

      - `"claude-sonnet-4-6"`

        Best combination of speed and intelligence

      - `"claude-haiku-4-5"`

      - `"claude-haiku-4-5-20251001"`

      - `"claude-opus-4-5"`

        **Deprecated**: Will reach end-of-life on January 22, 2027. Please migrate to claude-opus-5-5. Visit https://docs.anthropic.com/en/docs/resources/model-deprecations for more information.

        Powerful intelligence for long-running agents and coding

      - `"claude-opus-4-5-20251101"`

        **Deprecated**: Will reach end-of-life on January 22, 2027. Please migrate to claude-opus-5-5. Visit https://docs.anthropic.com/en/docs/resources/model-deprecations for more information.

        Powerful intelligence for long-running agents and coding

      - `string`

    - `effort: optional BetaManagedAgentsEffortLow or BetaManagedAgentsEffortMedium or BetaManagedAgentsEffortHigh or 2 more`

      How hard Claude works on each inference call. One of `low`, `medium`, `high`, `xhigh`, `max`. Always present; resolved to the per-model default at save time when not supplied.

      - `BetaManagedAgentsEffortLow object`

        Low effort. Favors latency over reasoning depth.

        - `type: "low"`

      - `BetaManagedAgentsEffortMedium object`

        Medium effort. Balances latency and reasoning depth.

        - `type: "medium"`

      - `BetaManagedAgentsEffortHigh object`

        High effort. Favors reasoning depth.

        - `type: "high"`

      - `BetaManagedAgentsEffortXHigh object`

        Extra-high effort. Not all models accept this level.

        - `type: "xhigh"`

      - `BetaManagedAgentsEffortMax object`

        Maximum effort. Favors reasoning depth over latency.

        - `type: "max"`

    - `inference_geo: optional string`

      Geographic region for model inference. When unset, requests fall through to the workspace's default_inference_geo.

    - `speed: optional "standard" or "fast"`

      Inference speed mode. `fast` provides significantly faster output token generation at premium pricing. Defaults to `standard`. Not all models support `fast`; invalid combinations are rejected at create time.

      - `"standard"`

      - `"fast"`

  - `multiagent: BetaManagedAgentsMultiagent or null`

    Multiagent orchestration configuration. Null when the agent is single-threaded.

    - `BetaManagedAgentsMultiagentCoordinator object`

      Resolved coordinator topology with a concrete agent roster.

      - `type: "coordinator"`

      - `agents: array of BetaManagedAgentsAgentReference or BetaManagedAgentsAdvisor`

        Agents the coordinator may spawn as session threads, each resolved to a specific version.

        - `BetaManagedAgentsAgentReference object`

          A resolved agent reference with a concrete version.

          - `type: "agent"`

          - `id: string`

          - `version: number`

            format: int32

        - `BetaManagedAgentsAdvisor object`

          Platform advisor roster entry: a model the session's primary thread may consult mid-turn.

          - `type: "advisor"`

          - `model: string`

            The advisor model id.

    - `BetaManagedAgentsMultiagent20261001 object`

      Resolved multiagent configuration with three members, each enabled or disabled on its own.

      - `type: "multiagent_20261001"`

      - `advisor: BetaManagedAgentsMultiagentAdvisor`

        Whether the session's primary thread can consult an advisor model.

        - `BetaManagedAgentsMultiagentAdvisorEnabled object`

          The session's primary thread can consult `model` mid-turn.

          - `type: "enabled"`

          - `model: string`

            The advisor model id.

        - `BetaManagedAgentsMultiagentAdvisorDisabled object`

          The agent has no advisor.

          - `type: "disabled"`

      - `subagents: BetaManagedAgentsMultiagentSubagents`

        Whether the agent can spawn session threads.

        - `BetaManagedAgentsMultiagentSubagentsEnabled object`

          The agent can spawn session threads.

          - `type: "enabled"`

          - `inline_agents: BetaManagedAgentsMultiagentInlineAgents`

            Whether the agent can define inline agents, which are not saved, when it spawns session threads.

            - `BetaManagedAgentsMultiagentInlineAgentsEnabled object`

              The agent can define inline agents.

              - `type: "enabled"`

            - `BetaManagedAgentsMultiagentInlineAgentsDisabled object`

              The agent cannot define inline agents.

              - `type: "disabled"`

          - `predefined_agents: array of BetaManagedAgentsAgentReference`

            Predefined agents, which are saved agents that this agent can spawn as session threads, each resolved to a specific version.

            - `type: "agent"`

            - `id: string`

            - `version: number`

              format: int32

        - `BetaManagedAgentsMultiagentSubagentsDisabled object`

          The agent cannot spawn session threads.

          - `type: "disabled"`

      - `workflows: BetaManagedAgentsMultiagentWorkflows`

        Whether the agent can start workflow runs.

        - `BetaManagedAgentsMultiagentWorkflowsEnabled object`

          The agent can start workflow runs.

          - `type: "enabled"`

          - `inline_agents: BetaManagedAgentsMultiagentInlineAgents`

            Whether a run's plan can define inline agents, which are not saved.

          - `predefined_agents: array of BetaManagedAgentsAgentReference`

            Predefined agents, which are saved agents that a run's plan can use, each resolved to a specific version.

            - `type: "agent"`

            - `id: string`

            - `version: number`

              format: int32

        - `BetaManagedAgentsMultiagentWorkflowsDisabled object`

          The agent cannot start workflow runs.

          - `type: "disabled"`

  - `name: string`

  - `skills: array of BetaManagedAgentsAnthropicSkill or BetaManagedAgentsCustomSkill`

    - `BetaManagedAgentsAnthropicSkill object`

      A resolved Anthropic-managed skill.

      - `type: "anthropic"`

      - `skill_id: string`

      - `version: string`

    - `BetaManagedAgentsCustomSkill object`

      A resolved user-created custom skill.

      - `type: "custom"`

      - `skill_id: string`

      - `version: string`

  - `system: string or null`

  - `tools: array of BetaManagedAgentsAgentToolset20260401 or BetaManagedAgentsMCPToolset or BetaManagedAgentsCustomTool`

    - `BetaManagedAgentsAgentToolset20260401 object`

      - `type: "agent_toolset_20260401"`

      - `configs: array of BetaManagedAgentsAgentToolConfig`

        - `BetaManagedAgentsBashToolConfig object`

          Configuration for the bash tool.

          - `type: "bash"`

          - `enabled: boolean`

          - `name: "bash"`

          - `permission_policy: BetaManagedAgentsAlwaysAllowPolicy or BetaManagedAgentsAlwaysAskPolicy or BetaManagedAgentsAutoPolicy`

            Permission policy for tool execution.

            - `BetaManagedAgentsAlwaysAllowPolicy object`

              Tool calls are automatically approved without user confirmation.

              - `type: "always_allow"`

            - `BetaManagedAgentsAlwaysAskPolicy object`

              Tool calls require user confirmation before execution.

              - `type: "always_ask"`

            - `BetaManagedAgentsAutoPolicy object`

              The server decides each tool call individually: it judges, from the tool, its input, and the session content so far, whether the call is safe to execute or high-risk, and evaluates it to allow when judged safe and to deny when judged high-risk. A call the server cannot reach a judgement on evaluates to ask, or for some causes to deny, for example when the organization is out of credits or has reached a spend limit.

              - `type: "auto"`

        - `BetaManagedAgentsEditToolConfig object`

          Configuration for the edit tool.

          - `type: "edit"`

          - `enabled: boolean`

          - `name: "edit"`

          - `permission_policy: BetaManagedAgentsAlwaysAllowPolicy or BetaManagedAgentsAlwaysAskPolicy or BetaManagedAgentsAutoPolicy`

            Permission policy for tool execution.

            - `BetaManagedAgentsAlwaysAllowPolicy object`

              Tool calls are automatically approved without user confirmation.

            - `BetaManagedAgentsAlwaysAskPolicy object`

              Tool calls require user confirmation before execution.

            - `BetaManagedAgentsAutoPolicy object`

              The server decides each tool call individually: it judges, from the tool, its input, and the session content so far, whether the call is safe to execute or high-risk, and evaluates it to allow when judged safe and to deny when judged high-risk. A call the server cannot reach a judgement on evaluates to ask, or for some causes to deny, for example when the organization is out of credits or has reached a spend limit.

        - `BetaManagedAgentsReadToolConfig object`

          Configuration for the read tool.

          - `type: "read"`

          - `enabled: boolean`

          - `name: "read"`

          - `permission_policy: BetaManagedAgentsAlwaysAllowPolicy or BetaManagedAgentsAlwaysAskPolicy or BetaManagedAgentsAutoPolicy`

            Permission policy for tool execution.

            - `BetaManagedAgentsAlwaysAllowPolicy object`

              Tool calls are automatically approved without user confirmation.

            - `BetaManagedAgentsAlwaysAskPolicy object`

              Tool calls require user confirmation before execution.

            - `BetaManagedAgentsAutoPolicy object`

              The server decides each tool call individually: it judges, from the tool, its input, and the session content so far, whether the call is safe to execute or high-risk, and evaluates it to allow when judged safe and to deny when judged high-risk. A call the server cannot reach a judgement on evaluates to ask, or for some causes to deny, for example when the organization is out of credits or has reached a spend limit.

        - `BetaManagedAgentsWriteToolConfig object`

          Configuration for the write tool.

          - `type: "write"`

          - `enabled: boolean`

          - `name: "write"`

          - `permission_policy: BetaManagedAgentsAlwaysAllowPolicy or BetaManagedAgentsAlwaysAskPolicy or BetaManagedAgentsAutoPolicy`

            Permission policy for tool execution.

            - `BetaManagedAgentsAlwaysAllowPolicy object`

              Tool calls are automatically approved without user confirmation.

            - `BetaManagedAgentsAlwaysAskPolicy object`

              Tool calls require user confirmation before execution.

            - `BetaManagedAgentsAutoPolicy object`

              The server decides each tool call individually: it judges, from the tool, its input, and the session content so far, whether the call is safe to execute or high-risk, and evaluates it to allow when judged safe and to deny when judged high-risk. A call the server cannot reach a judgement on evaluates to ask, or for some causes to deny, for example when the organization is out of credits or has reached a spend limit.

        - `BetaManagedAgentsGlobToolConfig object`

          Configuration for the glob tool.

          - `type: "glob"`

          - `enabled: boolean`

          - `name: "glob"`

          - `permission_policy: BetaManagedAgentsAlwaysAllowPolicy or BetaManagedAgentsAlwaysAskPolicy or BetaManagedAgentsAutoPolicy`

            Permission policy for tool execution.

            - `BetaManagedAgentsAlwaysAllowPolicy object`

              Tool calls are automatically approved without user confirmation.

            - `BetaManagedAgentsAlwaysAskPolicy object`

              Tool calls require user confirmation before execution.

            - `BetaManagedAgentsAutoPolicy object`

              The server decides each tool call individually: it judges, from the tool, its input, and the session content so far, whether the call is safe to execute or high-risk, and evaluates it to allow when judged safe and to deny when judged high-risk. A call the server cannot reach a judgement on evaluates to ask, or for some causes to deny, for example when the organization is out of credits or has reached a spend limit.

        - `BetaManagedAgentsGrepToolConfig object`

          Configuration for the grep tool.

          - `type: "grep"`

          - `enabled: boolean`

          - `name: "grep"`

          - `permission_policy: BetaManagedAgentsAlwaysAllowPolicy or BetaManagedAgentsAlwaysAskPolicy or BetaManagedAgentsAutoPolicy`

            Permission policy for tool execution.

            - `BetaManagedAgentsAlwaysAllowPolicy object`

              Tool calls are automatically approved without user confirmation.

            - `BetaManagedAgentsAlwaysAskPolicy object`

              Tool calls require user confirmation before execution.

            - `BetaManagedAgentsAutoPolicy object`

              The server decides each tool call individually: it judges, from the tool, its input, and the session content so far, whether the call is safe to execute or high-risk, and evaluates it to allow when judged safe and to deny when judged high-risk. A call the server cannot reach a judgement on evaluates to ask, or for some causes to deny, for example when the organization is out of credits or has reached a spend limit.

        - `BetaManagedAgentsWebFetchToolConfig object`

          Configuration for the web_fetch tool.

          - `type: "web_fetch"`

          - `enabled: boolean`

          - `name: "web_fetch"`

          - `permission_policy: BetaManagedAgentsAlwaysAllowPolicy or BetaManagedAgentsAlwaysAskPolicy or BetaManagedAgentsAutoPolicy`

            Permission policy for tool execution.

            - `BetaManagedAgentsAlwaysAllowPolicy object`

              Tool calls are automatically approved without user confirmation.

            - `BetaManagedAgentsAlwaysAskPolicy object`

              Tool calls require user confirmation before execution.

            - `BetaManagedAgentsAutoPolicy object`

              The server decides each tool call individually: it judges, from the tool, its input, and the session content so far, whether the call is safe to execute or high-risk, and evaluates it to allow when judged safe and to deny when judged high-risk. A call the server cannot reach a judgement on evaluates to ask, or for some causes to deny, for example when the organization is out of credits or has reached a spend limit.

          - `url_sources: BetaManagedAgentsWebFetchURLSources or null`

            Which sources contribute URLs the tool may fetch, always in the object form. Null when not set, which allows every source.

            - `client_tool_results: BetaManagedAgentsWebFetchURLSourceToolFilter or null`

              Which custom tools' results contribute URLs that may be fetched. Null when not set, which allows every custom tool's results.

              - `BetaManagedAgentsWebFetchURLSourceAll object`

                Every URL from this source may be fetched. This is the default.

                - `type: "all"`

              - `BetaManagedAgentsWebFetchURLSourceNone object`

                This source contributes no URLs that may be fetched.

                - `type: "none"`

              - `BetaManagedAgentsWebFetchURLSourceOnly object`

                Only the named tools' results contribute URLs that may be fetched.

                - `type: "only"`

                - `tools: array of BetaManagedAgentsWebFetchURLSourceToolReference`

                  The tools whose results contribute. Between 1 and 128 entries, each with a different name. An empty list is rejected; use "none" to allow no tool's results.

                  - `type: "tool_reference"`

                    Must be "tool_reference".

                  - `name: string`

                    Name of the tool. Compared exactly, so upper and lower case letters are different.

                    minLength: 1, maxLength: 128

              - `BetaManagedAgentsWebFetchURLSourceExcept object`

                Every tool's results contribute URLs that may be fetched, except the named tools' results.

                - `type: "except"`

                - `tools: array of BetaManagedAgentsWebFetchURLSourceToolReference`

                  The tools whose results do not contribute. Between 1 and 128 entries, each with a different name. An empty list is rejected; use "all" to leave out no tool's results.

                  - `type: "tool_reference"`

                    Must be "tool_reference".

                  - `name: string`

                    Name of the tool. Compared exactly, so upper and lower case letters are different.

                    minLength: 1, maxLength: 128

            - `server_tool_results: BetaManagedAgentsWebFetchURLSourceToolFilter or null`

              Which of the web_search and web_fetch tools' results contribute URLs that may be fetched. Null when not set, which allows both.

            - `user_input: BetaManagedAgentsWebFetchURLSourceUserInput or null`

              Whether URLs in the text of user messages may be fetched. Null when not set, which allows them.

              - `BetaManagedAgentsWebFetchURLSourceAll object`

                Every URL from this source may be fetched. This is the default.

              - `BetaManagedAgentsWebFetchURLSourceNone object`

                This source contributes no URLs that may be fetched.

          - `allowed_domains: optional array of string`

          - `blocked_domains: optional array of string`

          - `max_content_tokens: optional number or null`

            format: int32

        - `BetaManagedAgentsWebSearchToolConfig object`

          Configuration for the web_search tool.

          - `type: "web_search"`

          - `enabled: boolean`

          - `name: "web_search"`

          - `permission_policy: BetaManagedAgentsAlwaysAllowPolicy or BetaManagedAgentsAlwaysAskPolicy or BetaManagedAgentsAutoPolicy`

            Permission policy for tool execution.

            - `BetaManagedAgentsAlwaysAllowPolicy object`

              Tool calls are automatically approved without user confirmation.

            - `BetaManagedAgentsAlwaysAskPolicy object`

              Tool calls require user confirmation before execution.

            - `BetaManagedAgentsAutoPolicy object`

              The server decides each tool call individually: it judges, from the tool, its input, and the session content so far, whether the call is safe to execute or high-risk, and evaluates it to allow when judged safe and to deny when judged high-risk. A call the server cannot reach a judgement on evaluates to ask, or for some causes to deny, for example when the organization is out of credits or has reached a spend limit.

          - `allowed_domains: optional array of string`

          - `blocked_domains: optional array of string`

          - `user_location: optional BetaManagedAgentsUserLocation or null`

            Approximate user location for search result localization.

            - `type: "approximate"`

              Location precision. Only "approximate" is supported.

            - `city: optional string or null`

              City name.

              minLength: 1, maxLength: 255

            - `country: optional string or null`

              Two-letter ISO 3166-1 country code, uppercase.

              pattern: ^[A-Z]{2}$

            - `region: optional string or null`

              Region or state name.

              minLength: 1, maxLength: 255

            - `timezone: optional string or null`

              IANA timezone identifier, e.g. "America/Los_Angeles".

              minLength: 1, maxLength: 255

      - `default_config: BetaManagedAgentsAgentToolsetDefaultConfig`

        Resolved default configuration for agent tools.

        - `enabled: boolean`

        - `permission_policy: BetaManagedAgentsAlwaysAllowPolicy or BetaManagedAgentsAlwaysAskPolicy or BetaManagedAgentsAutoPolicy`

          Permission policy for tool execution.

          - `BetaManagedAgentsAlwaysAllowPolicy object`

            Tool calls are automatically approved without user confirmation.

          - `BetaManagedAgentsAlwaysAskPolicy object`

            Tool calls require user confirmation before execution.

          - `BetaManagedAgentsAutoPolicy object`

            The server decides each tool call individually: it judges, from the tool, its input, and the session content so far, whether the call is safe to execute or high-risk, and evaluates it to allow when judged safe and to deny when judged high-risk. A call the server cannot reach a judgement on evaluates to ask, or for some causes to deny, for example when the organization is out of credits or has reached a spend limit.

    - `BetaManagedAgentsMCPToolset object`

      - `type: "mcp_toolset"`

      - `configs: array of BetaManagedAgentsMCPToolConfig`

        - `enabled: boolean`

        - `name: string`

        - `permission_policy: BetaManagedAgentsAlwaysAllowPolicy or BetaManagedAgentsAlwaysAskPolicy or BetaManagedAgentsAutoPolicy`

          Permission policy for tool execution.

          - `BetaManagedAgentsAlwaysAllowPolicy object`

            Tool calls are automatically approved without user confirmation.

          - `BetaManagedAgentsAlwaysAskPolicy object`

            Tool calls require user confirmation before execution.

          - `BetaManagedAgentsAutoPolicy object`

            The server decides each tool call individually: it judges, from the tool, its input, and the session content so far, whether the call is safe to execute or high-risk, and evaluates it to allow when judged safe and to deny when judged high-risk. A call the server cannot reach a judgement on evaluates to ask, or for some causes to deny, for example when the organization is out of credits or has reached a spend limit.

      - `default_config: BetaManagedAgentsMCPToolsetDefaultConfig`

        Resolved default configuration for all tools from an MCP server.

        - `enabled: boolean`

        - `permission_policy: BetaManagedAgentsAlwaysAllowPolicy or BetaManagedAgentsAlwaysAskPolicy or BetaManagedAgentsAutoPolicy`

          Permission policy for tool execution.

          - `BetaManagedAgentsAlwaysAllowPolicy object`

            Tool calls are automatically approved without user confirmation.

          - `BetaManagedAgentsAlwaysAskPolicy object`

            Tool calls require user confirmation before execution.

          - `BetaManagedAgentsAutoPolicy object`

            The server decides each tool call individually: it judges, from the tool, its input, and the session content so far, whether the call is safe to execute or high-risk, and evaluates it to allow when judged safe and to deny when judged high-risk. A call the server cannot reach a judgement on evaluates to ask, or for some causes to deny, for example when the organization is out of credits or has reached a spend limit.

      - `mcp_server_name: string`

    - `BetaManagedAgentsCustomTool object`

      A custom tool as returned in API responses.

      - `type: "custom"`

      - `description: string`

      - `input_schema: BetaManagedAgentsCustomToolInputSchema`

        JSON Schema for custom tool input parameters.

        - `type: "object"`

        - `properties: optional map[unknown] or null`

        - `required: optional array of string or null`

      - `name: string`

      - `permission_policy: optional BetaManagedAgentsAlwaysAllowPolicy or BetaManagedAgentsAlwaysAskPolicy or BetaManagedAgentsAutoPolicy`

        Permission policy for this tool. Can be absent when none was set, which means always_allow.

        - `BetaManagedAgentsAlwaysAllowPolicy object`

          Tool calls are automatically approved without user confirmation.

        - `BetaManagedAgentsAlwaysAskPolicy object`

          Tool calls require user confirmation before execution.

        - `BetaManagedAgentsAutoPolicy object`

          The server decides each tool call individually: it judges, from the tool, its input, and the session content so far, whether the call is safe to execute or high-risk, and evaluates it to allow when judged safe and to deny when judged high-risk. A call the server cannot reach a judgement on evaluates to ask, or for some causes to deny, for example when the organization is out of credits or has reached a spend limit.

  - `updated_at: string`

    A timestamp in RFC 3339 format

    format: date-time

  - `version: number`

    The agent's current version. Starts at 1 and increments when the agent is modified.

    format: int32

### Beta Managed Agents Agent Reference

- `BetaManagedAgentsAgentReference object`

  A resolved agent reference with a concrete version.

  - `type: "agent"`

  - `id: string`

  - `version: number`

    format: int32

### Beta Managed Agents Agent Tool Config

- `BetaManagedAgentsAgentToolConfig = BetaManagedAgentsBashToolConfig or BetaManagedAgentsEditToolConfig or BetaManagedAgentsReadToolConfig or 5 more`

  Configuration for a specific agent tool.

  - `BetaManagedAgentsBashToolConfig object`

    Configuration for the bash tool.

    - `type: "bash"`

    - `enabled: boolean`

    - `name: "bash"`

    - `permission_policy: BetaManagedAgentsAlwaysAllowPolicy or BetaManagedAgentsAlwaysAskPolicy or BetaManagedAgentsAutoPolicy`

      Permission policy for tool execution.

      - `BetaManagedAgentsAlwaysAllowPolicy object`

        Tool calls are automatically approved without user confirmation.

        - `type: "always_allow"`

      - `BetaManagedAgentsAlwaysAskPolicy object`

        Tool calls require user confirmation before execution.

        - `type: "always_ask"`

      - `BetaManagedAgentsAutoPolicy object`

        The server decides each tool call individually: it judges, from the tool, its input, and the session content so far, whether the call is safe to execute or high-risk, and evaluates it to allow when judged safe and to deny when judged high-risk. A call the server cannot reach a judgement on evaluates to ask, or for some causes to deny, for example when the organization is out of credits or has reached a spend limit.

        - `type: "auto"`

  - `BetaManagedAgentsEditToolConfig object`

    Configuration for the edit tool.

    - `type: "edit"`

    - `enabled: boolean`

    - `name: "edit"`

    - `permission_policy: BetaManagedAgentsAlwaysAllowPolicy or BetaManagedAgentsAlwaysAskPolicy or BetaManagedAgentsAutoPolicy`

      Permission policy for tool execution.

      - `BetaManagedAgentsAlwaysAllowPolicy object`

        Tool calls are automatically approved without user confirmation.

      - `BetaManagedAgentsAlwaysAskPolicy object`

        Tool calls require user confirmation before execution.

      - `BetaManagedAgentsAutoPolicy object`

        The server decides each tool call individually: it judges, from the tool, its input, and the session content so far, whether the call is safe to execute or high-risk, and evaluates it to allow when judged safe and to deny when judged high-risk. A call the server cannot reach a judgement on evaluates to ask, or for some causes to deny, for example when the organization is out of credits or has reached a spend limit.

  - `BetaManagedAgentsReadToolConfig object`

    Configuration for the read tool.

    - `type: "read"`

    - `enabled: boolean`

    - `name: "read"`

    - `permission_policy: BetaManagedAgentsAlwaysAllowPolicy or BetaManagedAgentsAlwaysAskPolicy or BetaManagedAgentsAutoPolicy`

      Permission policy for tool execution.

      - `BetaManagedAgentsAlwaysAllowPolicy object`

        Tool calls are automatically approved without user confirmation.

      - `BetaManagedAgentsAlwaysAskPolicy object`

        Tool calls require user confirmation before execution.

      - `BetaManagedAgentsAutoPolicy object`

        The server decides each tool call individually: it judges, from the tool, its input, and the session content so far, whether the call is safe to execute or high-risk, and evaluates it to allow when judged safe and to deny when judged high-risk. A call the server cannot reach a judgement on evaluates to ask, or for some causes to deny, for example when the organization is out of credits or has reached a spend limit.

  - `BetaManagedAgentsWriteToolConfig object`

    Configuration for the write tool.

    - `type: "write"`

    - `enabled: boolean`

    - `name: "write"`

    - `permission_policy: BetaManagedAgentsAlwaysAllowPolicy or BetaManagedAgentsAlwaysAskPolicy or BetaManagedAgentsAutoPolicy`

      Permission policy for tool execution.

      - `BetaManagedAgentsAlwaysAllowPolicy object`

        Tool calls are automatically approved without user confirmation.

      - `BetaManagedAgentsAlwaysAskPolicy object`

        Tool calls require user confirmation before execution.

      - `BetaManagedAgentsAutoPolicy object`

        The server decides each tool call individually: it judges, from the tool, its input, and the session content so far, whether the call is safe to execute or high-risk, and evaluates it to allow when judged safe and to deny when judged high-risk. A call the server cannot reach a judgement on evaluates to ask, or for some causes to deny, for example when the organization is out of credits or has reached a spend limit.

  - `BetaManagedAgentsGlobToolConfig object`

    Configuration for the glob tool.

    - `type: "glob"`

    - `enabled: boolean`

    - `name: "glob"`

    - `permission_policy: BetaManagedAgentsAlwaysAllowPolicy or BetaManagedAgentsAlwaysAskPolicy or BetaManagedAgentsAutoPolicy`

      Permission policy for tool execution.

      - `BetaManagedAgentsAlwaysAllowPolicy object`

        Tool calls are automatically approved without user confirmation.

      - `BetaManagedAgentsAlwaysAskPolicy object`

        Tool calls require user confirmation before execution.

      - `BetaManagedAgentsAutoPolicy object`

        The server decides each tool call individually: it judges, from the tool, its input, and the session content so far, whether the call is safe to execute or high-risk, and evaluates it to allow when judged safe and to deny when judged high-risk. A call the server cannot reach a judgement on evaluates to ask, or for some causes to deny, for example when the organization is out of credits or has reached a spend limit.

  - `BetaManagedAgentsGrepToolConfig object`

    Configuration for the grep tool.

    - `type: "grep"`

    - `enabled: boolean`

    - `name: "grep"`

    - `permission_policy: BetaManagedAgentsAlwaysAllowPolicy or BetaManagedAgentsAlwaysAskPolicy or BetaManagedAgentsAutoPolicy`

      Permission policy for tool execution.

      - `BetaManagedAgentsAlwaysAllowPolicy object`

        Tool calls are automatically approved without user confirmation.

      - `BetaManagedAgentsAlwaysAskPolicy object`

        Tool calls require user confirmation before execution.

      - `BetaManagedAgentsAutoPolicy object`

        The server decides each tool call individually: it judges, from the tool, its input, and the session content so far, whether the call is safe to execute or high-risk, and evaluates it to allow when judged safe and to deny when judged high-risk. A call the server cannot reach a judgement on evaluates to ask, or for some causes to deny, for example when the organization is out of credits or has reached a spend limit.

  - `BetaManagedAgentsWebFetchToolConfig object`

    Configuration for the web_fetch tool.

    - `type: "web_fetch"`

    - `enabled: boolean`

    - `name: "web_fetch"`

    - `permission_policy: BetaManagedAgentsAlwaysAllowPolicy or BetaManagedAgentsAlwaysAskPolicy or BetaManagedAgentsAutoPolicy`

      Permission policy for tool execution.

      - `BetaManagedAgentsAlwaysAllowPolicy object`

        Tool calls are automatically approved without user confirmation.

      - `BetaManagedAgentsAlwaysAskPolicy object`

        Tool calls require user confirmation before execution.

      - `BetaManagedAgentsAutoPolicy object`

        The server decides each tool call individually: it judges, from the tool, its input, and the session content so far, whether the call is safe to execute or high-risk, and evaluates it to allow when judged safe and to deny when judged high-risk. A call the server cannot reach a judgement on evaluates to ask, or for some causes to deny, for example when the organization is out of credits or has reached a spend limit.

    - `url_sources: BetaManagedAgentsWebFetchURLSources or null`

      Which sources contribute URLs the tool may fetch, always in the object form. Null when not set, which allows every source.

      - `client_tool_results: BetaManagedAgentsWebFetchURLSourceToolFilter or null`

        Which custom tools' results contribute URLs that may be fetched. Null when not set, which allows every custom tool's results.

        - `BetaManagedAgentsWebFetchURLSourceAll object`

          Every URL from this source may be fetched. This is the default.

          - `type: "all"`

        - `BetaManagedAgentsWebFetchURLSourceNone object`

          This source contributes no URLs that may be fetched.

          - `type: "none"`

        - `BetaManagedAgentsWebFetchURLSourceOnly object`

          Only the named tools' results contribute URLs that may be fetched.

          - `type: "only"`

          - `tools: array of BetaManagedAgentsWebFetchURLSourceToolReference`

            The tools whose results contribute. Between 1 and 128 entries, each with a different name. An empty list is rejected; use "none" to allow no tool's results.

            - `type: "tool_reference"`

              Must be "tool_reference".

            - `name: string`

              Name of the tool. Compared exactly, so upper and lower case letters are different.

              minLength: 1, maxLength: 128

        - `BetaManagedAgentsWebFetchURLSourceExcept object`

          Every tool's results contribute URLs that may be fetched, except the named tools' results.

          - `type: "except"`

          - `tools: array of BetaManagedAgentsWebFetchURLSourceToolReference`

            The tools whose results do not contribute. Between 1 and 128 entries, each with a different name. An empty list is rejected; use "all" to leave out no tool's results.

            - `type: "tool_reference"`

              Must be "tool_reference".

            - `name: string`

              Name of the tool. Compared exactly, so upper and lower case letters are different.

              minLength: 1, maxLength: 128

      - `server_tool_results: BetaManagedAgentsWebFetchURLSourceToolFilter or null`

        Which of the web_search and web_fetch tools' results contribute URLs that may be fetched. Null when not set, which allows both.

      - `user_input: BetaManagedAgentsWebFetchURLSourceUserInput or null`

        Whether URLs in the text of user messages may be fetched. Null when not set, which allows them.

        - `BetaManagedAgentsWebFetchURLSourceAll object`

          Every URL from this source may be fetched. This is the default.

        - `BetaManagedAgentsWebFetchURLSourceNone object`

          This source contributes no URLs that may be fetched.

    - `allowed_domains: optional array of string`

    - `blocked_domains: optional array of string`

    - `max_content_tokens: optional number or null`

      format: int32

  - `BetaManagedAgentsWebSearchToolConfig object`

    Configuration for the web_search tool.

    - `type: "web_search"`

    - `enabled: boolean`

    - `name: "web_search"`

    - `permission_policy: BetaManagedAgentsAlwaysAllowPolicy or BetaManagedAgentsAlwaysAskPolicy or BetaManagedAgentsAutoPolicy`

      Permission policy for tool execution.

      - `BetaManagedAgentsAlwaysAllowPolicy object`

        Tool calls are automatically approved without user confirmation.

      - `BetaManagedAgentsAlwaysAskPolicy object`

        Tool calls require user confirmation before execution.

      - `BetaManagedAgentsAutoPolicy object`

        The server decides each tool call individually: it judges, from the tool, its input, and the session content so far, whether the call is safe to execute or high-risk, and evaluates it to allow when judged safe and to deny when judged high-risk. A call the server cannot reach a judgement on evaluates to ask, or for some causes to deny, for example when the organization is out of credits or has reached a spend limit.

    - `allowed_domains: optional array of string`

    - `blocked_domains: optional array of string`

    - `user_location: optional BetaManagedAgentsUserLocation or null`

      Approximate user location for search result localization.

      - `type: "approximate"`

        Location precision. Only "approximate" is supported.

      - `city: optional string or null`

        City name.

        minLength: 1, maxLength: 255

      - `country: optional string or null`

        Two-letter ISO 3166-1 country code, uppercase.

        pattern: ^[A-Z]{2}$

      - `region: optional string or null`

        Region or state name.

        minLength: 1, maxLength: 255

      - `timezone: optional string or null`

        IANA timezone identifier, e.g. "America/Los_Angeles".

        minLength: 1, maxLength: 255

### Beta Managed Agents Agent Tool Config Params

- `BetaManagedAgentsAgentToolConfigParams = BetaManagedAgentsBashToolConfigParams or BetaManagedAgentsEditToolConfigParams or BetaManagedAgentsReadToolConfigParams or 5 more`

  Configuration override for a specific tool within a toolset.

  - `BetaManagedAgentsBashToolConfigParams object`

    Configuration override for the bash tool.

    - `type: optional "bash"`

    - `name: "bash"`

      Must be "bash".

    - `enabled: optional boolean or null`

      Whether this tool is enabled and available to Claude. Overrides the default_config setting.

    - `permission_policy: optional BetaManagedAgentsAlwaysAllowPolicy or BetaManagedAgentsAlwaysAskPolicy or BetaManagedAgentsAutoPolicy or null`

      Permission policy for this tool. Controls whether tool calls are auto-approved or require confirmation.

      - `BetaManagedAgentsAlwaysAllowPolicy object`

        Tool calls are automatically approved without user confirmation.

        - `type: "always_allow"`

      - `BetaManagedAgentsAlwaysAskPolicy object`

        Tool calls require user confirmation before execution.

        - `type: "always_ask"`

      - `BetaManagedAgentsAutoPolicy object`

        The server decides each tool call individually: it judges, from the tool, its input, and the session content so far, whether the call is safe to execute or high-risk, and evaluates it to allow when judged safe and to deny when judged high-risk. A call the server cannot reach a judgement on evaluates to ask, or for some causes to deny, for example when the organization is out of credits or has reached a spend limit.

        - `type: "auto"`

  - `BetaManagedAgentsEditToolConfigParams object`

    Configuration override for the edit tool.

    - `type: optional "edit"`

    - `name: "edit"`

      Must be "edit".

    - `enabled: optional boolean or null`

      Whether this tool is enabled and available to Claude. Overrides the default_config setting.

    - `permission_policy: optional BetaManagedAgentsAlwaysAllowPolicy or BetaManagedAgentsAlwaysAskPolicy or BetaManagedAgentsAutoPolicy or null`

      Permission policy for this tool. Controls whether tool calls are auto-approved or require confirmation.

      - `BetaManagedAgentsAlwaysAllowPolicy object`

        Tool calls are automatically approved without user confirmation.

      - `BetaManagedAgentsAlwaysAskPolicy object`

        Tool calls require user confirmation before execution.

      - `BetaManagedAgentsAutoPolicy object`

        The server decides each tool call individually: it judges, from the tool, its input, and the session content so far, whether the call is safe to execute or high-risk, and evaluates it to allow when judged safe and to deny when judged high-risk. A call the server cannot reach a judgement on evaluates to ask, or for some causes to deny, for example when the organization is out of credits or has reached a spend limit.

  - `BetaManagedAgentsReadToolConfigParams object`

    Configuration override for the read tool.

    - `type: optional "read"`

    - `name: "read"`

      Must be "read".

    - `enabled: optional boolean or null`

      Whether this tool is enabled and available to Claude. Overrides the default_config setting.

    - `permission_policy: optional BetaManagedAgentsAlwaysAllowPolicy or BetaManagedAgentsAlwaysAskPolicy or BetaManagedAgentsAutoPolicy or null`

      Permission policy for this tool. Controls whether tool calls are auto-approved or require confirmation.

      - `BetaManagedAgentsAlwaysAllowPolicy object`

        Tool calls are automatically approved without user confirmation.

      - `BetaManagedAgentsAlwaysAskPolicy object`

        Tool calls require user confirmation before execution.

      - `BetaManagedAgentsAutoPolicy object`

        The server decides each tool call individually: it judges, from the tool, its input, and the session content so far, whether the call is safe to execute or high-risk, and evaluates it to allow when judged safe and to deny when judged high-risk. A call the server cannot reach a judgement on evaluates to ask, or for some causes to deny, for example when the organization is out of credits or has reached a spend limit.

  - `BetaManagedAgentsWriteToolConfigParams object`

    Configuration override for the write tool.

    - `type: optional "write"`

    - `name: "write"`

      Must be "write".

    - `enabled: optional boolean or null`

      Whether this tool is enabled and available to Claude. Overrides the default_config setting.

    - `permission_policy: optional BetaManagedAgentsAlwaysAllowPolicy or BetaManagedAgentsAlwaysAskPolicy or BetaManagedAgentsAutoPolicy or null`

      Permission policy for this tool. Controls whether tool calls are auto-approved or require confirmation.

      - `BetaManagedAgentsAlwaysAllowPolicy object`

        Tool calls are automatically approved without user confirmation.

      - `BetaManagedAgentsAlwaysAskPolicy object`

        Tool calls require user confirmation before execution.

      - `BetaManagedAgentsAutoPolicy object`

        The server decides each tool call individually: it judges, from the tool, its input, and the session content so far, whether the call is safe to execute or high-risk, and evaluates it to allow when judged safe and to deny when judged high-risk. A call the server cannot reach a judgement on evaluates to ask, or for some causes to deny, for example when the organization is out of credits or has reached a spend limit.

  - `BetaManagedAgentsGlobToolConfigParams object`

    Configuration override for the glob tool.

    - `type: optional "glob"`

    - `name: "glob"`

      Must be "glob".

    - `enabled: optional boolean or null`

      Whether this tool is enabled and available to Claude. Overrides the default_config setting.

    - `permission_policy: optional BetaManagedAgentsAlwaysAllowPolicy or BetaManagedAgentsAlwaysAskPolicy or BetaManagedAgentsAutoPolicy or null`

      Permission policy for this tool. Controls whether tool calls are auto-approved or require confirmation.

      - `BetaManagedAgentsAlwaysAllowPolicy object`

        Tool calls are automatically approved without user confirmation.

      - `BetaManagedAgentsAlwaysAskPolicy object`

        Tool calls require user confirmation before execution.

      - `BetaManagedAgentsAutoPolicy object`

        The server decides each tool call individually: it judges, from the tool, its input, and the session content so far, whether the call is safe to execute or high-risk, and evaluates it to allow when judged safe and to deny when judged high-risk. A call the server cannot reach a judgement on evaluates to ask, or for some causes to deny, for example when the organization is out of credits or has reached a spend limit.

  - `BetaManagedAgentsGrepToolConfigParams object`

    Configuration override for the grep tool.

    - `type: optional "grep"`

    - `name: "grep"`

      Must be "grep".

    - `enabled: optional boolean or null`

      Whether this tool is enabled and available to Claude. Overrides the default_config setting.

    - `permission_policy: optional BetaManagedAgentsAlwaysAllowPolicy or BetaManagedAgentsAlwaysAskPolicy or BetaManagedAgentsAutoPolicy or null`

      Permission policy for this tool. Controls whether tool calls are auto-approved or require confirmation.

      - `BetaManagedAgentsAlwaysAllowPolicy object`

        Tool calls are automatically approved without user confirmation.

      - `BetaManagedAgentsAlwaysAskPolicy object`

        Tool calls require user confirmation before execution.

      - `BetaManagedAgentsAutoPolicy object`

        The server decides each tool call individually: it judges, from the tool, its input, and the session content so far, whether the call is safe to execute or high-risk, and evaluates it to allow when judged safe and to deny when judged high-risk. A call the server cannot reach a judgement on evaluates to ask, or for some causes to deny, for example when the organization is out of credits or has reached a spend limit.

  - `BetaManagedAgentsWebFetchToolConfigParams object`

    Configuration override for the web_fetch tool.

    - `type: optional "web_fetch"`

    - `name: "web_fetch"`

      Must be "web_fetch".

    - `allowed_domains: optional array of string`

      Only fetch URLs whose host is one of these domains or a subdomain of one. Each entry is a plain hostname like "docs.example.com" (no scheme, port, or path). At most 64 entries; an empty list is rejected (omit the field instead). Cannot be combined with blocked_domains.

    - `blocked_domains: optional array of string`

      Never fetch URLs whose host is one of these domains or a subdomain of one. Each entry is a plain hostname like "ads.example.com" (no scheme, port, or path). At most 64 entries; an empty list is rejected (omit the field instead). Cannot be combined with allowed_domains.

    - `enabled: optional boolean or null`

      Whether this tool is enabled and available to Claude. Overrides the default_config setting.

    - `max_content_tokens: optional number or null`

      Maximum number of tokens of fetched text content to include in context per call. Does not apply to binary content such as PDFs.

      format: int32

    - `permission_policy: optional BetaManagedAgentsAlwaysAllowPolicy or BetaManagedAgentsAlwaysAskPolicy or BetaManagedAgentsAutoPolicy or null`

      Permission policy for this tool. Controls whether tool calls are auto-approved or require confirmation.

      - `BetaManagedAgentsAlwaysAllowPolicy object`

        Tool calls are automatically approved without user confirmation.

      - `BetaManagedAgentsAlwaysAskPolicy object`

        Tool calls require user confirmation before execution.

      - `BetaManagedAgentsAutoPolicy object`

        The server decides each tool call individually: it judges, from the tool, its input, and the session content so far, whether the call is safe to execute or high-risk, and evaluates it to allow when judged safe and to deny when judged high-risk. A call the server cannot reach a judgement on evaluates to ask, or for some causes to deny, for example when the organization is out of credits or has reached a spend limit.

    - `url_sources: optional BetaManagedAgentsWebFetchURLSourcesParams or null`

      Which sources contribute URLs the tool may fetch. Omit to allow every source.

      - `client_tool_results: optional BetaManagedAgentsWebFetchURLSourceToolFilterParams or null`

        Which custom tools' results contribute URLs that may be fetched: "all" (the default), "none", or an only or except list. Each name in a list must be a custom tool in the same tools array.

        - `BetaManagedAgentsWebFetchURLSourceShorthand = "all" or "none"`

          String form of a url_sources value that has no field other than its type: "all" means {"type": "all"} and "none" means {"type": "none"}.

          - `"all"`

          - `"none"`

        - `BetaManagedAgentsWebFetchURLSourceToolFilter = BetaManagedAgentsWebFetchURLSourceAll or BetaManagedAgentsWebFetchURLSourceNone or BetaManagedAgentsWebFetchURLSourceOnly or BetaManagedAgentsWebFetchURLSourceExcept`

          Which tools' results contribute URLs that may be fetched.

          - `BetaManagedAgentsWebFetchURLSourceAll object`

            Every URL from this source may be fetched. This is the default.

            - `type: "all"`

          - `BetaManagedAgentsWebFetchURLSourceNone object`

            This source contributes no URLs that may be fetched.

            - `type: "none"`

          - `BetaManagedAgentsWebFetchURLSourceOnly object`

            Only the named tools' results contribute URLs that may be fetched.

            - `type: "only"`

            - `tools: array of BetaManagedAgentsWebFetchURLSourceToolReference`

              The tools whose results contribute. Between 1 and 128 entries, each with a different name. An empty list is rejected; use "none" to allow no tool's results.

              - `type: "tool_reference"`

                Must be "tool_reference".

              - `name: string`

                Name of the tool. Compared exactly, so upper and lower case letters are different.

                minLength: 1, maxLength: 128

          - `BetaManagedAgentsWebFetchURLSourceExcept object`

            Every tool's results contribute URLs that may be fetched, except the named tools' results.

            - `type: "except"`

            - `tools: array of BetaManagedAgentsWebFetchURLSourceToolReference`

              The tools whose results do not contribute. Between 1 and 128 entries, each with a different name. An empty list is rejected; use "all" to leave out no tool's results.

              - `type: "tool_reference"`

                Must be "tool_reference".

              - `name: string`

                Name of the tool. Compared exactly, so upper and lower case letters are different.

                minLength: 1, maxLength: 128

      - `server_tool_results: optional BetaManagedAgentsWebFetchURLSourceToolFilterParams or null`

        Which of the web_search and web_fetch tools' results contribute URLs that may be fetched: "all" (the default), "none", or an only or except list. Each name in a list must be "web_search" or "web_fetch".

      - `user_input: optional BetaManagedAgentsWebFetchURLSourceUserInputParams or null`

        Whether URLs in the text of user messages may be fetched: "all" (the default) or "none".

        - `BetaManagedAgentsWebFetchURLSourceShorthand = "all" or "none"`

          String form of a url_sources value that has no field other than its type: "all" means {"type": "all"} and "none" means {"type": "none"}.

        - `BetaManagedAgentsWebFetchURLSourceUserInput = BetaManagedAgentsWebFetchURLSourceAll or BetaManagedAgentsWebFetchURLSourceNone`

          Whether URLs in the text of user messages may be fetched.

          - `BetaManagedAgentsWebFetchURLSourceAll object`

            Every URL from this source may be fetched. This is the default.

          - `BetaManagedAgentsWebFetchURLSourceNone object`

            This source contributes no URLs that may be fetched.

  - `BetaManagedAgentsWebSearchToolConfigParams object`

    Configuration override for the web_search tool.

    - `type: optional "web_search"`

    - `name: "web_search"`

      Must be "web_search".

    - `allowed_domains: optional array of string`

      Only return search results whose host is one of these domains or a subdomain of one. Each entry is a plain hostname like "docs.example.com" (no scheme or port; an optional path suffix is accepted). At most 64 entries; an empty list is rejected (omit the field instead). Cannot be combined with blocked_domains.

    - `blocked_domains: optional array of string`

      Never return search results whose host is one of these domains or a subdomain of one. Each entry is a plain hostname like "ads.example.com" (no scheme or port; an optional path suffix is accepted). At most 64 entries; an empty list is rejected (omit the field instead). Cannot be combined with allowed_domains.

    - `enabled: optional boolean or null`

      Whether this tool is enabled and available to Claude. Overrides the default_config setting.

    - `permission_policy: optional BetaManagedAgentsAlwaysAllowPolicy or BetaManagedAgentsAlwaysAskPolicy or BetaManagedAgentsAutoPolicy or null`

      Permission policy for this tool. Controls whether tool calls are auto-approved or require confirmation.

      - `BetaManagedAgentsAlwaysAllowPolicy object`

        Tool calls are automatically approved without user confirmation.

      - `BetaManagedAgentsAlwaysAskPolicy object`

        Tool calls require user confirmation before execution.

      - `BetaManagedAgentsAutoPolicy object`

        The server decides each tool call individually: it judges, from the tool, its input, and the session content so far, whether the call is safe to execute or high-risk, and evaluates it to allow when judged safe and to deny when judged high-risk. A call the server cannot reach a judgement on evaluates to ask, or for some causes to deny, for example when the organization is out of credits or has reached a spend limit.

    - `user_location: optional BetaManagedAgentsUserLocation or null`

      Approximate user location for search result localization.

      - `type: "approximate"`

        Location precision. Only "approximate" is supported.

      - `city: optional string or null`

        City name.

        minLength: 1, maxLength: 255

      - `country: optional string or null`

        Two-letter ISO 3166-1 country code, uppercase.

        pattern: ^[A-Z]{2}$

      - `region: optional string or null`

        Region or state name.

        minLength: 1, maxLength: 255

      - `timezone: optional string or null`

        IANA timezone identifier, e.g. "America/Los_Angeles".

        minLength: 1, maxLength: 255

### Beta Managed Agents Agent Toolset Default Config

- `BetaManagedAgentsAgentToolsetDefaultConfig object`

  Resolved default configuration for agent tools.

  - `enabled: boolean`

  - `permission_policy: BetaManagedAgentsAlwaysAllowPolicy or BetaManagedAgentsAlwaysAskPolicy or BetaManagedAgentsAutoPolicy`

    Permission policy for tool execution.

    - `BetaManagedAgentsAlwaysAllowPolicy object`

      Tool calls are automatically approved without user confirmation.

      - `type: "always_allow"`

    - `BetaManagedAgentsAlwaysAskPolicy object`

      Tool calls require user confirmation before execution.

      - `type: "always_ask"`

    - `BetaManagedAgentsAutoPolicy object`

      The server decides each tool call individually: it judges, from the tool, its input, and the session content so far, whether the call is safe to execute or high-risk, and evaluates it to allow when judged safe and to deny when judged high-risk. A call the server cannot reach a judgement on evaluates to ask, or for some causes to deny, for example when the organization is out of credits or has reached a spend limit.

      - `type: "auto"`

### Beta Managed Agents Agent Toolset Default Config Params

- `BetaManagedAgentsAgentToolsetDefaultConfigParams object`

  Default configuration for all tools in a toolset.

  - `enabled: optional boolean or null`

    Whether tools are enabled and available to Claude by default. Defaults to true if not specified.

  - `permission_policy: optional BetaManagedAgentsAlwaysAllowPolicy or BetaManagedAgentsAlwaysAskPolicy or BetaManagedAgentsAutoPolicy or null`

    Default permission policy for tools. Controls whether tool calls are auto-approved or require confirmation.

    - `BetaManagedAgentsAlwaysAllowPolicy object`

      Tool calls are automatically approved without user confirmation.

      - `type: "always_allow"`

    - `BetaManagedAgentsAlwaysAskPolicy object`

      Tool calls require user confirmation before execution.

      - `type: "always_ask"`

    - `BetaManagedAgentsAutoPolicy object`

      The server decides each tool call individually: it judges, from the tool, its input, and the session content so far, whether the call is safe to execute or high-risk, and evaluates it to allow when judged safe and to deny when judged high-risk. A call the server cannot reach a judgement on evaluates to ask, or for some causes to deny, for example when the organization is out of credits or has reached a spend limit.

      - `type: "auto"`

### Beta Managed Agents Agent Toolset20260401

- `BetaManagedAgentsAgentToolset20260401 object`

  - `type: "agent_toolset_20260401"`

  - `configs: array of BetaManagedAgentsAgentToolConfig`

    - `BetaManagedAgentsBashToolConfig object`

      Configuration for the bash tool.

      - `type: "bash"`

      - `enabled: boolean`

      - `name: "bash"`

      - `permission_policy: BetaManagedAgentsAlwaysAllowPolicy or BetaManagedAgentsAlwaysAskPolicy or BetaManagedAgentsAutoPolicy`

        Permission policy for tool execution.

        - `BetaManagedAgentsAlwaysAllowPolicy object`

          Tool calls are automatically approved without user confirmation.

          - `type: "always_allow"`

        - `BetaManagedAgentsAlwaysAskPolicy object`

          Tool calls require user confirmation before execution.

          - `type: "always_ask"`

        - `BetaManagedAgentsAutoPolicy object`

          The server decides each tool call individually: it judges, from the tool, its input, and the session content so far, whether the call is safe to execute or high-risk, and evaluates it to allow when judged safe and to deny when judged high-risk. A call the server cannot reach a judgement on evaluates to ask, or for some causes to deny, for example when the organization is out of credits or has reached a spend limit.

          - `type: "auto"`

    - `BetaManagedAgentsEditToolConfig object`

      Configuration for the edit tool.

      - `type: "edit"`

      - `enabled: boolean`

      - `name: "edit"`

      - `permission_policy: BetaManagedAgentsAlwaysAllowPolicy or BetaManagedAgentsAlwaysAskPolicy or BetaManagedAgentsAutoPolicy`

        Permission policy for tool execution.

        - `BetaManagedAgentsAlwaysAllowPolicy object`

          Tool calls are automatically approved without user confirmation.

        - `BetaManagedAgentsAlwaysAskPolicy object`

          Tool calls require user confirmation before execution.

        - `BetaManagedAgentsAutoPolicy object`

          The server decides each tool call individually: it judges, from the tool, its input, and the session content so far, whether the call is safe to execute or high-risk, and evaluates it to allow when judged safe and to deny when judged high-risk. A call the server cannot reach a judgement on evaluates to ask, or for some causes to deny, for example when the organization is out of credits or has reached a spend limit.

    - `BetaManagedAgentsReadToolConfig object`

      Configuration for the read tool.

      - `type: "read"`

      - `enabled: boolean`

      - `name: "read"`

      - `permission_policy: BetaManagedAgentsAlwaysAllowPolicy or BetaManagedAgentsAlwaysAskPolicy or BetaManagedAgentsAutoPolicy`

        Permission policy for tool execution.

        - `BetaManagedAgentsAlwaysAllowPolicy object`

          Tool calls are automatically approved without user confirmation.

        - `BetaManagedAgentsAlwaysAskPolicy object`

          Tool calls require user confirmation before execution.

        - `BetaManagedAgentsAutoPolicy object`

          The server decides each tool call individually: it judges, from the tool, its input, and the session content so far, whether the call is safe to execute or high-risk, and evaluates it to allow when judged safe and to deny when judged high-risk. A call the server cannot reach a judgement on evaluates to ask, or for some causes to deny, for example when the organization is out of credits or has reached a spend limit.

    - `BetaManagedAgentsWriteToolConfig object`

      Configuration for the write tool.

      - `type: "write"`

      - `enabled: boolean`

      - `name: "write"`

      - `permission_policy: BetaManagedAgentsAlwaysAllowPolicy or BetaManagedAgentsAlwaysAskPolicy or BetaManagedAgentsAutoPolicy`

        Permission policy for tool execution.

        - `BetaManagedAgentsAlwaysAllowPolicy object`

          Tool calls are automatically approved without user confirmation.

        - `BetaManagedAgentsAlwaysAskPolicy object`

          Tool calls require user confirmation before execution.

        - `BetaManagedAgentsAutoPolicy object`

          The server decides each tool call individually: it judges, from the tool, its input, and the session content so far, whether the call is safe to execute or high-risk, and evaluates it to allow when judged safe and to deny when judged high-risk. A call the server cannot reach a judgement on evaluates to ask, or for some causes to deny, for example when the organization is out of credits or has reached a spend limit.

    - `BetaManagedAgentsGlobToolConfig object`

      Configuration for the glob tool.

      - `type: "glob"`

      - `enabled: boolean`

      - `name: "glob"`

      - `permission_policy: BetaManagedAgentsAlwaysAllowPolicy or BetaManagedAgentsAlwaysAskPolicy or BetaManagedAgentsAutoPolicy`

        Permission policy for tool execution.

        - `BetaManagedAgentsAlwaysAllowPolicy object`

          Tool calls are automatically approved without user confirmation.

        - `BetaManagedAgentsAlwaysAskPolicy object`

          Tool calls require user confirmation before execution.

        - `BetaManagedAgentsAutoPolicy object`

          The server decides each tool call individually: it judges, from the tool, its input, and the session content so far, whether the call is safe to execute or high-risk, and evaluates it to allow when judged safe and to deny when judged high-risk. A call the server cannot reach a judgement on evaluates to ask, or for some causes to deny, for example when the organization is out of credits or has reached a spend limit.

    - `BetaManagedAgentsGrepToolConfig object`

      Configuration for the grep tool.

      - `type: "grep"`

      - `enabled: boolean`

      - `name: "grep"`

      - `permission_policy: BetaManagedAgentsAlwaysAllowPolicy or BetaManagedAgentsAlwaysAskPolicy or BetaManagedAgentsAutoPolicy`

        Permission policy for tool execution.

        - `BetaManagedAgentsAlwaysAllowPolicy object`

          Tool calls are automatically approved without user confirmation.

        - `BetaManagedAgentsAlwaysAskPolicy object`

          Tool calls require user confirmation before execution.

        - `BetaManagedAgentsAutoPolicy object`

          The server decides each tool call individually: it judges, from the tool, its input, and the session content so far, whether the call is safe to execute or high-risk, and evaluates it to allow when judged safe and to deny when judged high-risk. A call the server cannot reach a judgement on evaluates to ask, or for some causes to deny, for example when the organization is out of credits or has reached a spend limit.

    - `BetaManagedAgentsWebFetchToolConfig object`

      Configuration for the web_fetch tool.

      - `type: "web_fetch"`

      - `enabled: boolean`

      - `name: "web_fetch"`

      - `permission_policy: BetaManagedAgentsAlwaysAllowPolicy or BetaManagedAgentsAlwaysAskPolicy or BetaManagedAgentsAutoPolicy`

        Permission policy for tool execution.

        - `BetaManagedAgentsAlwaysAllowPolicy object`

          Tool calls are automatically approved without user confirmation.

        - `BetaManagedAgentsAlwaysAskPolicy object`

          Tool calls require user confirmation before execution.

        - `BetaManagedAgentsAutoPolicy object`

          The server decides each tool call individually: it judges, from the tool, its input, and the session content so far, whether the call is safe to execute or high-risk, and evaluates it to allow when judged safe and to deny when judged high-risk. A call the server cannot reach a judgement on evaluates to ask, or for some causes to deny, for example when the organization is out of credits or has reached a spend limit.

      - `url_sources: BetaManagedAgentsWebFetchURLSources or null`

        Which sources contribute URLs the tool may fetch, always in the object form. Null when not set, which allows every source.

        - `client_tool_results: BetaManagedAgentsWebFetchURLSourceToolFilter or null`

          Which custom tools' results contribute URLs that may be fetched. Null when not set, which allows every custom tool's results.

          - `BetaManagedAgentsWebFetchURLSourceAll object`

            Every URL from this source may be fetched. This is the default.

            - `type: "all"`

          - `BetaManagedAgentsWebFetchURLSourceNone object`

            This source contributes no URLs that may be fetched.

            - `type: "none"`

          - `BetaManagedAgentsWebFetchURLSourceOnly object`

            Only the named tools' results contribute URLs that may be fetched.

            - `type: "only"`

            - `tools: array of BetaManagedAgentsWebFetchURLSourceToolReference`

              The tools whose results contribute. Between 1 and 128 entries, each with a different name. An empty list is rejected; use "none" to allow no tool's results.

              - `type: "tool_reference"`

                Must be "tool_reference".

              - `name: string`

                Name of the tool. Compared exactly, so upper and lower case letters are different.

                minLength: 1, maxLength: 128

          - `BetaManagedAgentsWebFetchURLSourceExcept object`

            Every tool's results contribute URLs that may be fetched, except the named tools' results.

            - `type: "except"`

            - `tools: array of BetaManagedAgentsWebFetchURLSourceToolReference`

              The tools whose results do not contribute. Between 1 and 128 entries, each with a different name. An empty list is rejected; use "all" to leave out no tool's results.

              - `type: "tool_reference"`

                Must be "tool_reference".

              - `name: string`

                Name of the tool. Compared exactly, so upper and lower case letters are different.

                minLength: 1, maxLength: 128

        - `server_tool_results: BetaManagedAgentsWebFetchURLSourceToolFilter or null`

          Which of the web_search and web_fetch tools' results contribute URLs that may be fetched. Null when not set, which allows both.

        - `user_input: BetaManagedAgentsWebFetchURLSourceUserInput or null`

          Whether URLs in the text of user messages may be fetched. Null when not set, which allows them.

          - `BetaManagedAgentsWebFetchURLSourceAll object`

            Every URL from this source may be fetched. This is the default.

          - `BetaManagedAgentsWebFetchURLSourceNone object`

            This source contributes no URLs that may be fetched.

      - `allowed_domains: optional array of string`

      - `blocked_domains: optional array of string`

      - `max_content_tokens: optional number or null`

        format: int32

    - `BetaManagedAgentsWebSearchToolConfig object`

      Configuration for the web_search tool.

      - `type: "web_search"`

      - `enabled: boolean`

      - `name: "web_search"`

      - `permission_policy: BetaManagedAgentsAlwaysAllowPolicy or BetaManagedAgentsAlwaysAskPolicy or BetaManagedAgentsAutoPolicy`

        Permission policy for tool execution.

        - `BetaManagedAgentsAlwaysAllowPolicy object`

          Tool calls are automatically approved without user confirmation.

        - `BetaManagedAgentsAlwaysAskPolicy object`

          Tool calls require user confirmation before execution.

        - `BetaManagedAgentsAutoPolicy object`

          The server decides each tool call individually: it judges, from the tool, its input, and the session content so far, whether the call is safe to execute or high-risk, and evaluates it to allow when judged safe and to deny when judged high-risk. A call the server cannot reach a judgement on evaluates to ask, or for some causes to deny, for example when the organization is out of credits or has reached a spend limit.

      - `allowed_domains: optional array of string`

      - `blocked_domains: optional array of string`

      - `user_location: optional BetaManagedAgentsUserLocation or null`

        Approximate user location for search result localization.

        - `type: "approximate"`

          Location precision. Only "approximate" is supported.

        - `city: optional string or null`

          City name.

          minLength: 1, maxLength: 255

        - `country: optional string or null`

          Two-letter ISO 3166-1 country code, uppercase.

          pattern: ^[A-Z]{2}$

        - `region: optional string or null`

          Region or state name.

          minLength: 1, maxLength: 255

        - `timezone: optional string or null`

          IANA timezone identifier, e.g. "America/Los_Angeles".

          minLength: 1, maxLength: 255

  - `default_config: BetaManagedAgentsAgentToolsetDefaultConfig`

    Resolved default configuration for agent tools.

    - `enabled: boolean`

    - `permission_policy: BetaManagedAgentsAlwaysAllowPolicy or BetaManagedAgentsAlwaysAskPolicy or BetaManagedAgentsAutoPolicy`

      Permission policy for tool execution.

      - `BetaManagedAgentsAlwaysAllowPolicy object`

        Tool calls are automatically approved without user confirmation.

      - `BetaManagedAgentsAlwaysAskPolicy object`

        Tool calls require user confirmation before execution.

      - `BetaManagedAgentsAutoPolicy object`

        The server decides each tool call individually: it judges, from the tool, its input, and the session content so far, whether the call is safe to execute or high-risk, and evaluates it to allow when judged safe and to deny when judged high-risk. A call the server cannot reach a judgement on evaluates to ask, or for some causes to deny, for example when the organization is out of credits or has reached a spend limit.

### Beta Managed Agents Agent Toolset20260401 Bash Input

- `BetaManagedAgentsAgentToolset20260401BashInput object`

  Input payload for the `bash` tool of the
  `agent_toolset_20260401` toolset. All fields are optional;
  a normal invocation supplies `command`, while `restart=true`
  (with no `command`) reboots the runner-side bash session.

  - `command: optional string`

    Shell command to execute. Omit only when `restart` is true.

  - `restart: optional boolean`

    When true, restart the persistent bash session instead of
    running a command. Subsequent calls without `restart` will
    run against the fresh session.

  - `timeout_ms: optional number`

    Per-call timeout in milliseconds. Defaults to the
    runner-wide tool timeout when omitted or zero.

    minimum: 0

### Beta Managed Agents Agent Toolset20260401 Edit Input

- `BetaManagedAgentsAgentToolset20260401EditInput object`

  Input payload for the `edit` tool. Performs a string
  replacement in the named file; by default `old_string` must
  occur exactly once.

  - `file_path: string`

    Path of the file to edit.

  - `new_string: string`

    Replacement text.

  - `old_string: string`

    Substring to find and replace.

  - `replace_all: optional boolean`

    When true, replace every occurrence of `old_string`
    instead of requiring a unique match.

### Beta Managed Agents Agent Toolset20260401 Glob Input

- `BetaManagedAgentsAgentToolset20260401GlobInput object`

  Input payload for the `glob` tool. Returns paths matching a
  doublestar glob pattern, newest first.

  - `pattern: string`

    Doublestar glob pattern (e.g. `**/*.go`). Absolute patterns
    are only permitted when the runner is configured to allow
    them.

  - `path: optional string`

    Optional directory root to search under. Defaults to the
    runner's working directory.

### Beta Managed Agents Agent Toolset20260401 Grep Input

- `BetaManagedAgentsAgentToolset20260401GrepInput object`

  Input payload for the `grep` tool. Searches file contents for
  a regular expression, returning matching lines.

  - `pattern: string`

    Regular expression to search for.

  - `path: optional string`

    Optional directory root to search under. Defaults to the
    runner's working directory.

### Beta Managed Agents Agent Toolset20260401 Params

- `BetaManagedAgentsAgentToolset20260401Params object`

  Configuration for built-in agent tools. Use this to enable or disable groups of tools available to the agent.

  - `type: "agent_toolset_20260401"`

  - `configs: optional array of BetaManagedAgentsAgentToolConfigParams`

    Per-tool configuration overrides.

    - `BetaManagedAgentsBashToolConfigParams object`

      Configuration override for the bash tool.

      - `type: optional "bash"`

      - `name: "bash"`

        Must be "bash".

      - `enabled: optional boolean or null`

        Whether this tool is enabled and available to Claude. Overrides the default_config setting.

      - `permission_policy: optional BetaManagedAgentsAlwaysAllowPolicy or BetaManagedAgentsAlwaysAskPolicy or BetaManagedAgentsAutoPolicy or null`

        Permission policy for this tool. Controls whether tool calls are auto-approved or require confirmation.

        - `BetaManagedAgentsAlwaysAllowPolicy object`

          Tool calls are automatically approved without user confirmation.

          - `type: "always_allow"`

        - `BetaManagedAgentsAlwaysAskPolicy object`

          Tool calls require user confirmation before execution.

          - `type: "always_ask"`

        - `BetaManagedAgentsAutoPolicy object`

          The server decides each tool call individually: it judges, from the tool, its input, and the session content so far, whether the call is safe to execute or high-risk, and evaluates it to allow when judged safe and to deny when judged high-risk. A call the server cannot reach a judgement on evaluates to ask, or for some causes to deny, for example when the organization is out of credits or has reached a spend limit.

          - `type: "auto"`

    - `BetaManagedAgentsEditToolConfigParams object`

      Configuration override for the edit tool.

      - `type: optional "edit"`

      - `name: "edit"`

        Must be "edit".

      - `enabled: optional boolean or null`

        Whether this tool is enabled and available to Claude. Overrides the default_config setting.

      - `permission_policy: optional BetaManagedAgentsAlwaysAllowPolicy or BetaManagedAgentsAlwaysAskPolicy or BetaManagedAgentsAutoPolicy or null`

        Permission policy for this tool. Controls whether tool calls are auto-approved or require confirmation.

        - `BetaManagedAgentsAlwaysAllowPolicy object`

          Tool calls are automatically approved without user confirmation.

        - `BetaManagedAgentsAlwaysAskPolicy object`

          Tool calls require user confirmation before execution.

        - `BetaManagedAgentsAutoPolicy object`

          The server decides each tool call individually: it judges, from the tool, its input, and the session content so far, whether the call is safe to execute or high-risk, and evaluates it to allow when judged safe and to deny when judged high-risk. A call the server cannot reach a judgement on evaluates to ask, or for some causes to deny, for example when the organization is out of credits or has reached a spend limit.

    - `BetaManagedAgentsReadToolConfigParams object`

      Configuration override for the read tool.

      - `type: optional "read"`

      - `name: "read"`

        Must be "read".

      - `enabled: optional boolean or null`

        Whether this tool is enabled and available to Claude. Overrides the default_config setting.

      - `permission_policy: optional BetaManagedAgentsAlwaysAllowPolicy or BetaManagedAgentsAlwaysAskPolicy or BetaManagedAgentsAutoPolicy or null`

        Permission policy for this tool. Controls whether tool calls are auto-approved or require confirmation.

        - `BetaManagedAgentsAlwaysAllowPolicy object`

          Tool calls are automatically approved without user confirmation.

        - `BetaManagedAgentsAlwaysAskPolicy object`

          Tool calls require user confirmation before execution.

        - `BetaManagedAgentsAutoPolicy object`

          The server decides each tool call individually: it judges, from the tool, its input, and the session content so far, whether the call is safe to execute or high-risk, and evaluates it to allow when judged safe and to deny when judged high-risk. A call the server cannot reach a judgement on evaluates to ask, or for some causes to deny, for example when the organization is out of credits or has reached a spend limit.

    - `BetaManagedAgentsWriteToolConfigParams object`

      Configuration override for the write tool.

      - `type: optional "write"`

      - `name: "write"`

        Must be "write".

      - `enabled: optional boolean or null`

        Whether this tool is enabled and available to Claude. Overrides the default_config setting.

      - `permission_policy: optional BetaManagedAgentsAlwaysAllowPolicy or BetaManagedAgentsAlwaysAskPolicy or BetaManagedAgentsAutoPolicy or null`

        Permission policy for this tool. Controls whether tool calls are auto-approved or require confirmation.

        - `BetaManagedAgentsAlwaysAllowPolicy object`

          Tool calls are automatically approved without user confirmation.

        - `BetaManagedAgentsAlwaysAskPolicy object`

          Tool calls require user confirmation before execution.

        - `BetaManagedAgentsAutoPolicy object`

          The server decides each tool call individually: it judges, from the tool, its input, and the session content so far, whether the call is safe to execute or high-risk, and evaluates it to allow when judged safe and to deny when judged high-risk. A call the server cannot reach a judgement on evaluates to ask, or for some causes to deny, for example when the organization is out of credits or has reached a spend limit.

    - `BetaManagedAgentsGlobToolConfigParams object`

      Configuration override for the glob tool.

      - `type: optional "glob"`

      - `name: "glob"`

        Must be "glob".

      - `enabled: optional boolean or null`

        Whether this tool is enabled and available to Claude. Overrides the default_config setting.

      - `permission_policy: optional BetaManagedAgentsAlwaysAllowPolicy or BetaManagedAgentsAlwaysAskPolicy or BetaManagedAgentsAutoPolicy or null`

        Permission policy for this tool. Controls whether tool calls are auto-approved or require confirmation.

        - `BetaManagedAgentsAlwaysAllowPolicy object`

          Tool calls are automatically approved without user confirmation.

        - `BetaManagedAgentsAlwaysAskPolicy object`

          Tool calls require user confirmation before execution.

        - `BetaManagedAgentsAutoPolicy object`

          The server decides each tool call individually: it judges, from the tool, its input, and the session content so far, whether the call is safe to execute or high-risk, and evaluates it to allow when judged safe and to deny when judged high-risk. A call the server cannot reach a judgement on evaluates to ask, or for some causes to deny, for example when the organization is out of credits or has reached a spend limit.

    - `BetaManagedAgentsGrepToolConfigParams object`

      Configuration override for the grep tool.

      - `type: optional "grep"`

      - `name: "grep"`

        Must be "grep".

      - `enabled: optional boolean or null`

        Whether this tool is enabled and available to Claude. Overrides the default_config setting.

      - `permission_policy: optional BetaManagedAgentsAlwaysAllowPolicy or BetaManagedAgentsAlwaysAskPolicy or BetaManagedAgentsAutoPolicy or null`

        Permission policy for this tool. Controls whether tool calls are auto-approved or require confirmation.

        - `BetaManagedAgentsAlwaysAllowPolicy object`

          Tool calls are automatically approved without user confirmation.

        - `BetaManagedAgentsAlwaysAskPolicy object`

          Tool calls require user confirmation before execution.

        - `BetaManagedAgentsAutoPolicy object`

          The server decides each tool call individually: it judges, from the tool, its input, and the session content so far, whether the call is safe to execute or high-risk, and evaluates it to allow when judged safe and to deny when judged high-risk. A call the server cannot reach a judgement on evaluates to ask, or for some causes to deny, for example when the organization is out of credits or has reached a spend limit.

    - `BetaManagedAgentsWebFetchToolConfigParams object`

      Configuration override for the web_fetch tool.

      - `type: optional "web_fetch"`

      - `name: "web_fetch"`

        Must be "web_fetch".

      - `allowed_domains: optional array of string`

        Only fetch URLs whose host is one of these domains or a subdomain of one. Each entry is a plain hostname like "docs.example.com" (no scheme, port, or path). At most 64 entries; an empty list is rejected (omit the field instead). Cannot be combined with blocked_domains.

      - `blocked_domains: optional array of string`

        Never fetch URLs whose host is one of these domains or a subdomain of one. Each entry is a plain hostname like "ads.example.com" (no scheme, port, or path). At most 64 entries; an empty list is rejected (omit the field instead). Cannot be combined with allowed_domains.

      - `enabled: optional boolean or null`

        Whether this tool is enabled and available to Claude. Overrides the default_config setting.

      - `max_content_tokens: optional number or null`

        Maximum number of tokens of fetched text content to include in context per call. Does not apply to binary content such as PDFs.

        format: int32

      - `permission_policy: optional BetaManagedAgentsAlwaysAllowPolicy or BetaManagedAgentsAlwaysAskPolicy or BetaManagedAgentsAutoPolicy or null`

        Permission policy for this tool. Controls whether tool calls are auto-approved or require confirmation.

        - `BetaManagedAgentsAlwaysAllowPolicy object`

          Tool calls are automatically approved without user confirmation.

        - `BetaManagedAgentsAlwaysAskPolicy object`

          Tool calls require user confirmation before execution.

        - `BetaManagedAgentsAutoPolicy object`

          The server decides each tool call individually: it judges, from the tool, its input, and the session content so far, whether the call is safe to execute or high-risk, and evaluates it to allow when judged safe and to deny when judged high-risk. A call the server cannot reach a judgement on evaluates to ask, or for some causes to deny, for example when the organization is out of credits or has reached a spend limit.

      - `url_sources: optional BetaManagedAgentsWebFetchURLSourcesParams or null`

        Which sources contribute URLs the tool may fetch. Omit to allow every source.

        - `client_tool_results: optional BetaManagedAgentsWebFetchURLSourceToolFilterParams or null`

          Which custom tools' results contribute URLs that may be fetched: "all" (the default), "none", or an only or except list. Each name in a list must be a custom tool in the same tools array.

          - `BetaManagedAgentsWebFetchURLSourceShorthand = "all" or "none"`

            String form of a url_sources value that has no field other than its type: "all" means {"type": "all"} and "none" means {"type": "none"}.

            - `"all"`

            - `"none"`

          - `BetaManagedAgentsWebFetchURLSourceToolFilter = BetaManagedAgentsWebFetchURLSourceAll or BetaManagedAgentsWebFetchURLSourceNone or BetaManagedAgentsWebFetchURLSourceOnly or BetaManagedAgentsWebFetchURLSourceExcept`

            Which tools' results contribute URLs that may be fetched.

            - `BetaManagedAgentsWebFetchURLSourceAll object`

              Every URL from this source may be fetched. This is the default.

              - `type: "all"`

            - `BetaManagedAgentsWebFetchURLSourceNone object`

              This source contributes no URLs that may be fetched.

              - `type: "none"`

            - `BetaManagedAgentsWebFetchURLSourceOnly object`

              Only the named tools' results contribute URLs that may be fetched.

              - `type: "only"`

              - `tools: array of BetaManagedAgentsWebFetchURLSourceToolReference`

                The tools whose results contribute. Between 1 and 128 entries, each with a different name. An empty list is rejected; use "none" to allow no tool's results.

                - `type: "tool_reference"`

                  Must be "tool_reference".

                - `name: string`

                  Name of the tool. Compared exactly, so upper and lower case letters are different.

                  minLength: 1, maxLength: 128

            - `BetaManagedAgentsWebFetchURLSourceExcept object`

              Every tool's results contribute URLs that may be fetched, except the named tools' results.

              - `type: "except"`

              - `tools: array of BetaManagedAgentsWebFetchURLSourceToolReference`

                The tools whose results do not contribute. Between 1 and 128 entries, each with a different name. An empty list is rejected; use "all" to leave out no tool's results.

                - `type: "tool_reference"`

                  Must be "tool_reference".

                - `name: string`

                  Name of the tool. Compared exactly, so upper and lower case letters are different.

                  minLength: 1, maxLength: 128

        - `server_tool_results: optional BetaManagedAgentsWebFetchURLSourceToolFilterParams or null`

          Which of the web_search and web_fetch tools' results contribute URLs that may be fetched: "all" (the default), "none", or an only or except list. Each name in a list must be "web_search" or "web_fetch".

        - `user_input: optional BetaManagedAgentsWebFetchURLSourceUserInputParams or null`

          Whether URLs in the text of user messages may be fetched: "all" (the default) or "none".

          - `BetaManagedAgentsWebFetchURLSourceShorthand = "all" or "none"`

            String form of a url_sources value that has no field other than its type: "all" means {"type": "all"} and "none" means {"type": "none"}.

          - `BetaManagedAgentsWebFetchURLSourceUserInput = BetaManagedAgentsWebFetchURLSourceAll or BetaManagedAgentsWebFetchURLSourceNone`

            Whether URLs in the text of user messages may be fetched.

            - `BetaManagedAgentsWebFetchURLSourceAll object`

              Every URL from this source may be fetched. This is the default.

            - `BetaManagedAgentsWebFetchURLSourceNone object`

              This source contributes no URLs that may be fetched.

    - `BetaManagedAgentsWebSearchToolConfigParams object`

      Configuration override for the web_search tool.

      - `type: optional "web_search"`

      - `name: "web_search"`

        Must be "web_search".

      - `allowed_domains: optional array of string`

        Only return search results whose host is one of these domains or a subdomain of one. Each entry is a plain hostname like "docs.example.com" (no scheme or port; an optional path suffix is accepted). At most 64 entries; an empty list is rejected (omit the field instead). Cannot be combined with blocked_domains.

      - `blocked_domains: optional array of string`

        Never return search results whose host is one of these domains or a subdomain of one. Each entry is a plain hostname like "ads.example.com" (no scheme or port; an optional path suffix is accepted). At most 64 entries; an empty list is rejected (omit the field instead). Cannot be combined with allowed_domains.

      - `enabled: optional boolean or null`

        Whether this tool is enabled and available to Claude. Overrides the default_config setting.

      - `permission_policy: optional BetaManagedAgentsAlwaysAllowPolicy or BetaManagedAgentsAlwaysAskPolicy or BetaManagedAgentsAutoPolicy or null`

        Permission policy for this tool. Controls whether tool calls are auto-approved or require confirmation.

        - `BetaManagedAgentsAlwaysAllowPolicy object`

          Tool calls are automatically approved without user confirmation.

        - `BetaManagedAgentsAlwaysAskPolicy object`

          Tool calls require user confirmation before execution.

        - `BetaManagedAgentsAutoPolicy object`

          The server decides each tool call individually: it judges, from the tool, its input, and the session content so far, whether the call is safe to execute or high-risk, and evaluates it to allow when judged safe and to deny when judged high-risk. A call the server cannot reach a judgement on evaluates to ask, or for some causes to deny, for example when the organization is out of credits or has reached a spend limit.

      - `user_location: optional BetaManagedAgentsUserLocation or null`

        Approximate user location for search result localization.

        - `type: "approximate"`

          Location precision. Only "approximate" is supported.

        - `city: optional string or null`

          City name.

          minLength: 1, maxLength: 255

        - `country: optional string or null`

          Two-letter ISO 3166-1 country code, uppercase.

          pattern: ^[A-Z]{2}$

        - `region: optional string or null`

          Region or state name.

          minLength: 1, maxLength: 255

        - `timezone: optional string or null`

          IANA timezone identifier, e.g. "America/Los_Angeles".

          minLength: 1, maxLength: 255

  - `default_config: optional BetaManagedAgentsAgentToolsetDefaultConfigParams or null`

    Default configuration applied to all tools in this set.

    - `enabled: optional boolean or null`

      Whether tools are enabled and available to Claude by default. Defaults to true if not specified.

    - `permission_policy: optional BetaManagedAgentsAlwaysAllowPolicy or BetaManagedAgentsAlwaysAskPolicy or BetaManagedAgentsAutoPolicy or null`

      Default permission policy for tools. Controls whether tool calls are auto-approved or require confirmation.

      - `BetaManagedAgentsAlwaysAllowPolicy object`

        Tool calls are automatically approved without user confirmation.

      - `BetaManagedAgentsAlwaysAskPolicy object`

        Tool calls require user confirmation before execution.

      - `BetaManagedAgentsAutoPolicy object`

        The server decides each tool call individually: it judges, from the tool, its input, and the session content so far, whether the call is safe to execute or high-risk, and evaluates it to allow when judged safe and to deny when judged high-risk. A call the server cannot reach a judgement on evaluates to ask, or for some causes to deny, for example when the organization is out of credits or has reached a spend limit.

### Beta Managed Agents Agent Toolset20260401 Read Input

- `BetaManagedAgentsAgentToolset20260401ReadInput object`

  Input payload for the `read` tool. Reads file contents
  relative to the runner's working directory (or absolute when
  the runner permits).

  - `file_path: string`

    Path of the file to read.

  - `view_range: optional array of number`

    Optional `[start_line, end_line]` 1-indexed inclusive
    range. When omitted the entire file is returned.
    `end_line` of 0 or negative means "to end of file".

    minItems: 2, maxItems: 2

### Beta Managed Agents Agent Toolset20260401 Write Input

- `BetaManagedAgentsAgentToolset20260401WriteInput object`

  Input payload for the `write` tool. Writes (overwriting) the
  entire file contents.

  - `content: string`

    Full file contents to write.

  - `file_path: string`

    Path of the file to write.

### Beta Managed Agents Always Allow Policy

- `BetaManagedAgentsAlwaysAllowPolicy object`

  Tool calls are automatically approved without user confirmation.

  - `type: "always_allow"`

### Beta Managed Agents Always Ask Policy

- `BetaManagedAgentsAlwaysAskPolicy object`

  Tool calls require user confirmation before execution.

  - `type: "always_ask"`

### Beta Managed Agents Anthropic Skill

- `BetaManagedAgentsAnthropicSkill object`

  A resolved Anthropic-managed skill.

  - `type: "anthropic"`

  - `skill_id: string`

  - `version: string`

### Beta Managed Agents Anthropic Skill Params

- `BetaManagedAgentsAnthropicSkillParams object`

  An Anthropic-managed skill.

  - `type: "anthropic"`

  - `skill_id: string`

    Identifier of the Anthropic skill (e.g., "xlsx").

    minLength: 1, maxLength: 64

  - `version: optional string or null`

    Version to pin. Defaults to latest if omitted.

    minLength: 1, maxLength: 64

### Beta Managed Agents Auto Policy

- `BetaManagedAgentsAutoPolicy object`

  The server decides each tool call individually: it judges, from the tool, its input, and the session content so far, whether the call is safe to execute or high-risk, and evaluates it to allow when judged safe and to deny when judged high-risk. A call the server cannot reach a judgement on evaluates to ask, or for some causes to deny, for example when the organization is out of credits or has reached a spend limit.

  - `type: "auto"`

### Beta Managed Agents AWS Role Execution Identity

- `BetaManagedAgentsAWSRoleExecutionIdentity object`

  An AWS IAM role principal as returned in API responses.

  - `type: "aws_role"`

  - `role_arn: string`

    The IAM role's ARN.

### Beta Managed Agents AWS Role Execution Identity Params

- `BetaManagedAgentsAWSRoleExecutionIdentityParams object`

  An AWS IAM role principal.

  - `type: "aws_role"`

  - `role_arn: string`

    The IAM role's ARN, e.g. "arn:aws:iam::123456789012:role/my-agent-runner". Maximum 2048 characters.

    maxLength: 2048, pattern: ^arn:aws(-[a-z]+)*:iam::[0-9]{12}:role/[\w+=,.@/-]+$

### Beta Managed Agents Bash Tool Config

- `BetaManagedAgentsBashToolConfig object`

  Configuration for the bash tool.

  - `type: "bash"`

  - `enabled: boolean`

  - `name: "bash"`

  - `permission_policy: BetaManagedAgentsAlwaysAllowPolicy or BetaManagedAgentsAlwaysAskPolicy or BetaManagedAgentsAutoPolicy`

    Permission policy for tool execution.

    - `BetaManagedAgentsAlwaysAllowPolicy object`

      Tool calls are automatically approved without user confirmation.

      - `type: "always_allow"`

    - `BetaManagedAgentsAlwaysAskPolicy object`

      Tool calls require user confirmation before execution.

      - `type: "always_ask"`

    - `BetaManagedAgentsAutoPolicy object`

      The server decides each tool call individually: it judges, from the tool, its input, and the session content so far, whether the call is safe to execute or high-risk, and evaluates it to allow when judged safe and to deny when judged high-risk. A call the server cannot reach a judgement on evaluates to ask, or for some causes to deny, for example when the organization is out of credits or has reached a spend limit.

      - `type: "auto"`

### Beta Managed Agents Bash Tool Config Params

- `BetaManagedAgentsBashToolConfigParams object`

  Configuration override for the bash tool.

  - `type: optional "bash"`

  - `name: "bash"`

    Must be "bash".

  - `enabled: optional boolean or null`

    Whether this tool is enabled and available to Claude. Overrides the default_config setting.

  - `permission_policy: optional BetaManagedAgentsAlwaysAllowPolicy or BetaManagedAgentsAlwaysAskPolicy or BetaManagedAgentsAutoPolicy or null`

    Permission policy for this tool. Controls whether tool calls are auto-approved or require confirmation.

    - `BetaManagedAgentsAlwaysAllowPolicy object`

      Tool calls are automatically approved without user confirmation.

      - `type: "always_allow"`

    - `BetaManagedAgentsAlwaysAskPolicy object`

      Tool calls require user confirmation before execution.

      - `type: "always_ask"`

    - `BetaManagedAgentsAutoPolicy object`

      The server decides each tool call individually: it judges, from the tool, its input, and the session content so far, whether the call is safe to execute or high-risk, and evaluates it to allow when judged safe and to deny when judged high-risk. A call the server cannot reach a judgement on evaluates to ask, or for some causes to deny, for example when the organization is out of credits or has reached a spend limit.

      - `type: "auto"`

### Beta Managed Agents Custom Skill

- `BetaManagedAgentsCustomSkill object`

  A resolved user-created custom skill.

  - `type: "custom"`

  - `skill_id: string`

  - `version: string`

### Beta Managed Agents Custom Skill Params

- `BetaManagedAgentsCustomSkillParams object`

  A user-created custom skill.

  - `type: "custom"`

  - `skill_id: string`

    Tagged ID of the custom skill (e.g., "skill_01XJ5...").

    minLength: 1, maxLength: 64

  - `version: optional string or null`

    Version to pin. Defaults to latest if omitted.

    minLength: 1, maxLength: 64

### Beta Managed Agents Custom Tool

- `BetaManagedAgentsCustomTool object`

  A custom tool as returned in API responses.

  - `type: "custom"`

  - `description: string`

  - `input_schema: BetaManagedAgentsCustomToolInputSchema`

    JSON Schema for custom tool input parameters.

    - `type: "object"`

    - `properties: optional map[unknown] or null`

    - `required: optional array of string or null`

  - `name: string`

  - `permission_policy: optional BetaManagedAgentsAlwaysAllowPolicy or BetaManagedAgentsAlwaysAskPolicy or BetaManagedAgentsAutoPolicy`

    Permission policy for this tool. Can be absent when none was set, which means always_allow.

    - `BetaManagedAgentsAlwaysAllowPolicy object`

      Tool calls are automatically approved without user confirmation.

      - `type: "always_allow"`

    - `BetaManagedAgentsAlwaysAskPolicy object`

      Tool calls require user confirmation before execution.

      - `type: "always_ask"`

    - `BetaManagedAgentsAutoPolicy object`

      The server decides each tool call individually: it judges, from the tool, its input, and the session content so far, whether the call is safe to execute or high-risk, and evaluates it to allow when judged safe and to deny when judged high-risk. A call the server cannot reach a judgement on evaluates to ask, or for some causes to deny, for example when the organization is out of credits or has reached a spend limit.

      - `type: "auto"`

### Beta Managed Agents Custom Tool Input Schema

- `BetaManagedAgentsCustomToolInputSchema object`

  JSON Schema for custom tool input parameters.

  - `type: "object"`

  - `properties: optional map[unknown] or null`

  - `required: optional array of string or null`

### Beta Managed Agents Custom Tool Params

- `BetaManagedAgentsCustomToolParams object`

  A custom tool that the API client runs rather than the agent. Calls reach the client as `agent.custom_tool_use` events, and each event says what the client does next. The tool's `permission_policy` sets how the server decides each call: it allows the call (`always_allow`), asks for a `user.tool_confirmation` first (`always_ask`), or judges each call and can allow it, ask or refuse it (`auto`).

  - `type: "custom"`

  - `description: string`

    Description of what the tool does, shown to the agent to help it decide when to use the tool.

    minLength: 1

  - `input_schema: BetaManagedAgentsCustomToolInputSchema`

    JSON Schema defining the expected input parameters for the tool.

    - `type: "object"`

    - `properties: optional map[unknown] or null`

    - `required: optional array of string or null`

  - `name: string`

    Unique name for the tool. 1-128 characters; letters, digits, underscores, and hyphens.

    minLength: 1, maxLength: 128, pattern: ^[a-zA-Z0-9_-]{1,128}$

  - `permission_policy: optional BetaManagedAgentsAlwaysAllowPolicy or BetaManagedAgentsAlwaysAskPolicy or BetaManagedAgentsAutoPolicy or null`

    Permission policy for this tool, evaluated by the server for each call. The decision is in `evaluated_permission` on the call's `agent.custom_tool_use` event. On allow the client runs the tool and sends `user.custom_tool_result`. On ask the client first answers with `user.tool_confirmation` naming the event id and, if it allowed the call, runs the tool and sends `user.custom_tool_result` for the same id. On deny the client does not run the tool: the server closes the call with an error result itself, any result the client sends for that id has no effect, and the agent continues. Defaults to always_allow.

    - `BetaManagedAgentsAlwaysAllowPolicy object`

      Tool calls are automatically approved without user confirmation.

      - `type: "always_allow"`

    - `BetaManagedAgentsAlwaysAskPolicy object`

      Tool calls require user confirmation before execution.

      - `type: "always_ask"`

    - `BetaManagedAgentsAutoPolicy object`

      The server decides each tool call individually: it judges, from the tool, its input, and the session content so far, whether the call is safe to execute or high-risk, and evaluates it to allow when judged safe and to deny when judged high-risk. A call the server cannot reach a judgement on evaluates to ask, or for some causes to deny, for example when the organization is out of credits or has reached a spend limit.

      - `type: "auto"`

### Beta Managed Agents Edit Tool Config

- `BetaManagedAgentsEditToolConfig object`

  Configuration for the edit tool.

  - `type: "edit"`

  - `enabled: boolean`

  - `name: "edit"`

  - `permission_policy: BetaManagedAgentsAlwaysAllowPolicy or BetaManagedAgentsAlwaysAskPolicy or BetaManagedAgentsAutoPolicy`

    Permission policy for tool execution.

    - `BetaManagedAgentsAlwaysAllowPolicy object`

      Tool calls are automatically approved without user confirmation.

      - `type: "always_allow"`

    - `BetaManagedAgentsAlwaysAskPolicy object`

      Tool calls require user confirmation before execution.

      - `type: "always_ask"`

    - `BetaManagedAgentsAutoPolicy object`

      The server decides each tool call individually: it judges, from the tool, its input, and the session content so far, whether the call is safe to execute or high-risk, and evaluates it to allow when judged safe and to deny when judged high-risk. A call the server cannot reach a judgement on evaluates to ask, or for some causes to deny, for example when the organization is out of credits or has reached a spend limit.

      - `type: "auto"`

### Beta Managed Agents Edit Tool Config Params

- `BetaManagedAgentsEditToolConfigParams object`

  Configuration override for the edit tool.

  - `type: optional "edit"`

  - `name: "edit"`

    Must be "edit".

  - `enabled: optional boolean or null`

    Whether this tool is enabled and available to Claude. Overrides the default_config setting.

  - `permission_policy: optional BetaManagedAgentsAlwaysAllowPolicy or BetaManagedAgentsAlwaysAskPolicy or BetaManagedAgentsAutoPolicy or null`

    Permission policy for this tool. Controls whether tool calls are auto-approved or require confirmation.

    - `BetaManagedAgentsAlwaysAllowPolicy object`

      Tool calls are automatically approved without user confirmation.

      - `type: "always_allow"`

    - `BetaManagedAgentsAlwaysAskPolicy object`

      Tool calls require user confirmation before execution.

      - `type: "always_ask"`

    - `BetaManagedAgentsAutoPolicy object`

      The server decides each tool call individually: it judges, from the tool, its input, and the session content so far, whether the call is safe to execute or high-risk, and evaluates it to allow when judged safe and to deny when judged high-risk. A call the server cannot reach a judgement on evaluates to ask, or for some causes to deny, for example when the organization is out of credits or has reached a spend limit.

      - `type: "auto"`

### Beta Managed Agents Effort High

- `BetaManagedAgentsEffortHigh object`

  High effort. Favors reasoning depth.

  - `type: "high"`

### Beta Managed Agents Effort Low

- `BetaManagedAgentsEffortLow object`

  Low effort. Favors latency over reasoning depth.

  - `type: "low"`

### Beta Managed Agents Effort Max

- `BetaManagedAgentsEffortMax object`

  Maximum effort. Favors reasoning depth over latency.

  - `type: "max"`

### Beta Managed Agents Effort Medium

- `BetaManagedAgentsEffortMedium object`

  Medium effort. Balances latency and reasoning depth.

  - `type: "medium"`

### Beta Managed Agents Effort XHigh

- `BetaManagedAgentsEffortXHigh object`

  Extra-high effort. Not all models accept this level.

  - `type: "xhigh"`

### Beta Managed Agents Execution Identity

- `BetaManagedAgentsExecutionIdentity = BetaManagedAgentsAWSRoleExecutionIdentity or BetaManagedAgentsServiceAccountExecutionIdentity`

  Execution principal for runs of this agent as returned in API responses.

  - `BetaManagedAgentsAWSRoleExecutionIdentity object`

    An AWS IAM role principal as returned in API responses.

    - `type: "aws_role"`

    - `role_arn: string`

      The IAM role's ARN.

  - `BetaManagedAgentsServiceAccountExecutionIdentity object`

    The Anthropic-managed service account as returned in API responses.

    - `type: "service_account"`

### Beta Managed Agents Execution Identity Params

- `BetaManagedAgentsExecutionIdentityParams = BetaManagedAgentsAWSRoleExecutionIdentityParams or BetaManagedAgentsServiceAccountExecutionIdentityParams`

  Execution principal for runs of this agent: `service_account` (the default) or `aws_role`.

  - `BetaManagedAgentsAWSRoleExecutionIdentityParams object`

    An AWS IAM role principal.

    - `type: "aws_role"`

    - `role_arn: string`

      The IAM role's ARN, e.g. "arn:aws:iam::123456789012:role/my-agent-runner". Maximum 2048 characters.

      maxLength: 2048, pattern: ^arn:aws(-[a-z]+)*:iam::[0-9]{12}:role/[\w+=,.@/-]+$

  - `BetaManagedAgentsServiceAccountExecutionIdentityParams object`

    The Anthropic-managed service account — the default execution principal. Carries no identifier.

    - `type: "service_account"`

### Beta Managed Agents Glob Tool Config

- `BetaManagedAgentsGlobToolConfig object`

  Configuration for the glob tool.

  - `type: "glob"`

  - `enabled: boolean`

  - `name: "glob"`

  - `permission_policy: BetaManagedAgentsAlwaysAllowPolicy or BetaManagedAgentsAlwaysAskPolicy or BetaManagedAgentsAutoPolicy`

    Permission policy for tool execution.

    - `BetaManagedAgentsAlwaysAllowPolicy object`

      Tool calls are automatically approved without user confirmation.

      - `type: "always_allow"`

    - `BetaManagedAgentsAlwaysAskPolicy object`

      Tool calls require user confirmation before execution.

      - `type: "always_ask"`

    - `BetaManagedAgentsAutoPolicy object`

      The server decides each tool call individually: it judges, from the tool, its input, and the session content so far, whether the call is safe to execute or high-risk, and evaluates it to allow when judged safe and to deny when judged high-risk. A call the server cannot reach a judgement on evaluates to ask, or for some causes to deny, for example when the organization is out of credits or has reached a spend limit.

      - `type: "auto"`

### Beta Managed Agents Glob Tool Config Params

- `BetaManagedAgentsGlobToolConfigParams object`

  Configuration override for the glob tool.

  - `type: optional "glob"`

  - `name: "glob"`

    Must be "glob".

  - `enabled: optional boolean or null`

    Whether this tool is enabled and available to Claude. Overrides the default_config setting.

  - `permission_policy: optional BetaManagedAgentsAlwaysAllowPolicy or BetaManagedAgentsAlwaysAskPolicy or BetaManagedAgentsAutoPolicy or null`

    Permission policy for this tool. Controls whether tool calls are auto-approved or require confirmation.

    - `BetaManagedAgentsAlwaysAllowPolicy object`

      Tool calls are automatically approved without user confirmation.

      - `type: "always_allow"`

    - `BetaManagedAgentsAlwaysAskPolicy object`

      Tool calls require user confirmation before execution.

      - `type: "always_ask"`

    - `BetaManagedAgentsAutoPolicy object`

      The server decides each tool call individually: it judges, from the tool, its input, and the session content so far, whether the call is safe to execute or high-risk, and evaluates it to allow when judged safe and to deny when judged high-risk. A call the server cannot reach a judgement on evaluates to ask, or for some causes to deny, for example when the organization is out of credits or has reached a spend limit.

      - `type: "auto"`

### Beta Managed Agents Grep Tool Config

- `BetaManagedAgentsGrepToolConfig object`

  Configuration for the grep tool.

  - `type: "grep"`

  - `enabled: boolean`

  - `name: "grep"`

  - `permission_policy: BetaManagedAgentsAlwaysAllowPolicy or BetaManagedAgentsAlwaysAskPolicy or BetaManagedAgentsAutoPolicy`

    Permission policy for tool execution.

    - `BetaManagedAgentsAlwaysAllowPolicy object`

      Tool calls are automatically approved without user confirmation.

      - `type: "always_allow"`

    - `BetaManagedAgentsAlwaysAskPolicy object`

      Tool calls require user confirmation before execution.

      - `type: "always_ask"`

    - `BetaManagedAgentsAutoPolicy object`

      The server decides each tool call individually: it judges, from the tool, its input, and the session content so far, whether the call is safe to execute or high-risk, and evaluates it to allow when judged safe and to deny when judged high-risk. A call the server cannot reach a judgement on evaluates to ask, or for some causes to deny, for example when the organization is out of credits or has reached a spend limit.

      - `type: "auto"`

### Beta Managed Agents Grep Tool Config Params

- `BetaManagedAgentsGrepToolConfigParams object`

  Configuration override for the grep tool.

  - `type: optional "grep"`

  - `name: "grep"`

    Must be "grep".

  - `enabled: optional boolean or null`

    Whether this tool is enabled and available to Claude. Overrides the default_config setting.

  - `permission_policy: optional BetaManagedAgentsAlwaysAllowPolicy or BetaManagedAgentsAlwaysAskPolicy or BetaManagedAgentsAutoPolicy or null`

    Permission policy for this tool. Controls whether tool calls are auto-approved or require confirmation.

    - `BetaManagedAgentsAlwaysAllowPolicy object`

      Tool calls are automatically approved without user confirmation.

      - `type: "always_allow"`

    - `BetaManagedAgentsAlwaysAskPolicy object`

      Tool calls require user confirmation before execution.

      - `type: "always_ask"`

    - `BetaManagedAgentsAutoPolicy object`

      The server decides each tool call individually: it judges, from the tool, its input, and the session content so far, whether the call is safe to execute or high-risk, and evaluates it to allow when judged safe and to deny when judged high-risk. A call the server cannot reach a judgement on evaluates to ask, or for some causes to deny, for example when the organization is out of credits or has reached a spend limit.

      - `type: "auto"`

### Beta Managed Agents MCP Server URL Definition

- `BetaManagedAgentsMCPServerURLDefinition object`

  URL-based MCP server connection as returned in API responses.

  - `type: "url"`

  - `name: string`

  - `url: string`

### Beta Managed Agents MCP Tool Config

- `BetaManagedAgentsMCPToolConfig object`

  Resolved configuration for a specific MCP tool.

  - `enabled: boolean`

  - `name: string`

  - `permission_policy: BetaManagedAgentsAlwaysAllowPolicy or BetaManagedAgentsAlwaysAskPolicy or BetaManagedAgentsAutoPolicy`

    Permission policy for tool execution.

    - `BetaManagedAgentsAlwaysAllowPolicy object`

      Tool calls are automatically approved without user confirmation.

      - `type: "always_allow"`

    - `BetaManagedAgentsAlwaysAskPolicy object`

      Tool calls require user confirmation before execution.

      - `type: "always_ask"`

    - `BetaManagedAgentsAutoPolicy object`

      The server decides each tool call individually: it judges, from the tool, its input, and the session content so far, whether the call is safe to execute or high-risk, and evaluates it to allow when judged safe and to deny when judged high-risk. A call the server cannot reach a judgement on evaluates to ask, or for some causes to deny, for example when the organization is out of credits or has reached a spend limit.

      - `type: "auto"`

### Beta Managed Agents MCP Tool Config Params

- `BetaManagedAgentsMCPToolConfigParams object`

  Configuration override for a specific MCP tool.

  - `name: string`

    Name of the MCP tool to configure. 1-128 characters.

    minLength: 1, maxLength: 128

  - `enabled: optional boolean or null`

    Whether this tool is enabled. Overrides the `default_config` setting.

  - `permission_policy: optional BetaManagedAgentsAlwaysAllowPolicy or BetaManagedAgentsAlwaysAskPolicy or BetaManagedAgentsAutoPolicy or null`

    Permission policy for this tool. Overrides the `default_config` setting.

    - `BetaManagedAgentsAlwaysAllowPolicy object`

      Tool calls are automatically approved without user confirmation.

      - `type: "always_allow"`

    - `BetaManagedAgentsAlwaysAskPolicy object`

      Tool calls require user confirmation before execution.

      - `type: "always_ask"`

    - `BetaManagedAgentsAutoPolicy object`

      The server decides each tool call individually: it judges, from the tool, its input, and the session content so far, whether the call is safe to execute or high-risk, and evaluates it to allow when judged safe and to deny when judged high-risk. A call the server cannot reach a judgement on evaluates to ask, or for some causes to deny, for example when the organization is out of credits or has reached a spend limit.

      - `type: "auto"`

### Beta Managed Agents MCP Toolset

- `BetaManagedAgentsMCPToolset object`

  - `type: "mcp_toolset"`

  - `configs: array of BetaManagedAgentsMCPToolConfig`

    - `enabled: boolean`

    - `name: string`

    - `permission_policy: BetaManagedAgentsAlwaysAllowPolicy or BetaManagedAgentsAlwaysAskPolicy or BetaManagedAgentsAutoPolicy`

      Permission policy for tool execution.

      - `BetaManagedAgentsAlwaysAllowPolicy object`

        Tool calls are automatically approved without user confirmation.

        - `type: "always_allow"`

      - `BetaManagedAgentsAlwaysAskPolicy object`

        Tool calls require user confirmation before execution.

        - `type: "always_ask"`

      - `BetaManagedAgentsAutoPolicy object`

        The server decides each tool call individually: it judges, from the tool, its input, and the session content so far, whether the call is safe to execute or high-risk, and evaluates it to allow when judged safe and to deny when judged high-risk. A call the server cannot reach a judgement on evaluates to ask, or for some causes to deny, for example when the organization is out of credits or has reached a spend limit.

        - `type: "auto"`

  - `default_config: BetaManagedAgentsMCPToolsetDefaultConfig`

    Resolved default configuration for all tools from an MCP server.

    - `enabled: boolean`

    - `permission_policy: BetaManagedAgentsAlwaysAllowPolicy or BetaManagedAgentsAlwaysAskPolicy or BetaManagedAgentsAutoPolicy`

      Permission policy for tool execution.

      - `BetaManagedAgentsAlwaysAllowPolicy object`

        Tool calls are automatically approved without user confirmation.

      - `BetaManagedAgentsAlwaysAskPolicy object`

        Tool calls require user confirmation before execution.

      - `BetaManagedAgentsAutoPolicy object`

        The server decides each tool call individually: it judges, from the tool, its input, and the session content so far, whether the call is safe to execute or high-risk, and evaluates it to allow when judged safe and to deny when judged high-risk. A call the server cannot reach a judgement on evaluates to ask, or for some causes to deny, for example when the organization is out of credits or has reached a spend limit.

  - `mcp_server_name: string`

### Beta Managed Agents MCP Toolset Default Config

- `BetaManagedAgentsMCPToolsetDefaultConfig object`

  Resolved default configuration for all tools from an MCP server.

  - `enabled: boolean`

  - `permission_policy: BetaManagedAgentsAlwaysAllowPolicy or BetaManagedAgentsAlwaysAskPolicy or BetaManagedAgentsAutoPolicy`

    Permission policy for tool execution.

    - `BetaManagedAgentsAlwaysAllowPolicy object`

      Tool calls are automatically approved without user confirmation.

      - `type: "always_allow"`

    - `BetaManagedAgentsAlwaysAskPolicy object`

      Tool calls require user confirmation before execution.

      - `type: "always_ask"`

    - `BetaManagedAgentsAutoPolicy object`

      The server decides each tool call individually: it judges, from the tool, its input, and the session content so far, whether the call is safe to execute or high-risk, and evaluates it to allow when judged safe and to deny when judged high-risk. A call the server cannot reach a judgement on evaluates to ask, or for some causes to deny, for example when the organization is out of credits or has reached a spend limit.

      - `type: "auto"`

### Beta Managed Agents MCP Toolset Default Config Params

- `BetaManagedAgentsMCPToolsetDefaultConfigParams object`

  Default configuration for all tools from an MCP server.

  - `enabled: optional boolean or null`

    Whether tools are enabled by default. Defaults to true if not specified.

  - `permission_policy: optional BetaManagedAgentsAlwaysAllowPolicy or BetaManagedAgentsAlwaysAskPolicy or BetaManagedAgentsAutoPolicy or null`

    Default permission policy for tools from this server.

    - `BetaManagedAgentsAlwaysAllowPolicy object`

      Tool calls are automatically approved without user confirmation.

      - `type: "always_allow"`

    - `BetaManagedAgentsAlwaysAskPolicy object`

      Tool calls require user confirmation before execution.

      - `type: "always_ask"`

    - `BetaManagedAgentsAutoPolicy object`

      The server decides each tool call individually: it judges, from the tool, its input, and the session content so far, whether the call is safe to execute or high-risk, and evaluates it to allow when judged safe and to deny when judged high-risk. A call the server cannot reach a judgement on evaluates to ask, or for some causes to deny, for example when the organization is out of credits or has reached a spend limit.

      - `type: "auto"`

### Beta Managed Agents MCP Toolset Params

- `BetaManagedAgentsMCPToolsetParams object`

  Configuration for tools from an MCP server defined in `mcp_servers`.

  - `type: "mcp_toolset"`

  - `mcp_server_name: string`

    Name of the MCP server. Must match a server name from the mcp_servers array. 1-255 characters.

    minLength: 1, maxLength: 255

  - `configs: optional array of BetaManagedAgentsMCPToolConfigParams`

    Per-tool configuration overrides.

    - `name: string`

      Name of the MCP tool to configure. 1-128 characters.

      minLength: 1, maxLength: 128

    - `enabled: optional boolean or null`

      Whether this tool is enabled. Overrides the `default_config` setting.

    - `permission_policy: optional BetaManagedAgentsAlwaysAllowPolicy or BetaManagedAgentsAlwaysAskPolicy or BetaManagedAgentsAutoPolicy or null`

      Permission policy for this tool. Overrides the `default_config` setting.

      - `BetaManagedAgentsAlwaysAllowPolicy object`

        Tool calls are automatically approved without user confirmation.

        - `type: "always_allow"`

      - `BetaManagedAgentsAlwaysAskPolicy object`

        Tool calls require user confirmation before execution.

        - `type: "always_ask"`

      - `BetaManagedAgentsAutoPolicy object`

        The server decides each tool call individually: it judges, from the tool, its input, and the session content so far, whether the call is safe to execute or high-risk, and evaluates it to allow when judged safe and to deny when judged high-risk. A call the server cannot reach a judgement on evaluates to ask, or for some causes to deny, for example when the organization is out of credits or has reached a spend limit.

        - `type: "auto"`

  - `default_config: optional BetaManagedAgentsMCPToolsetDefaultConfigParams or null`

    Default configuration for all tools from this server.

    - `enabled: optional boolean or null`

      Whether tools are enabled by default. Defaults to true if not specified.

    - `permission_policy: optional BetaManagedAgentsAlwaysAllowPolicy or BetaManagedAgentsAlwaysAskPolicy or BetaManagedAgentsAutoPolicy or null`

      Default permission policy for tools from this server.

      - `BetaManagedAgentsAlwaysAllowPolicy object`

        Tool calls are automatically approved without user confirmation.

      - `BetaManagedAgentsAlwaysAskPolicy object`

        Tool calls require user confirmation before execution.

      - `BetaManagedAgentsAutoPolicy object`

        The server decides each tool call individually: it judges, from the tool, its input, and the session content so far, whether the call is safe to execute or high-risk, and evaluates it to allow when judged safe and to deny when judged high-risk. A call the server cannot reach a judgement on evaluates to ask, or for some causes to deny, for example when the organization is out of credits or has reached a spend limit.

### Beta Managed Agents Model

- `BetaManagedAgentsModel = "claude-opus-5-6" or "claude-sonnet-5-6" or "claude-fable-5-2" or 15 more or string`

  The model that will power your agent.

  See [models](https://docs.anthropic.com/en/docs/models-overview) for additional details and options.

  - `"claude-opus-5-6"`

    Powerful intelligence for coding, knowledge work, and long-running agents

  - `"claude-sonnet-5-6"`

    Efficient model for coding and agents

  - `"claude-fable-5-2"`

    Built for the most ambitious work in coding, enterprise workflows, and the sciences

  - `"claude-haiku-5-5"`

    Fastest model for high-volume, real-time tasks

  - `"claude-sonnet-5-5"`

    Efficient model for coding and agents

  - `"claude-opus-5-5"`

    Powerful intelligence for coding, knowledge work, and long-running agents

  - `"claude-fable-5-1"`

    Frontier intelligence for ambitious tasks across coding, scientific discovery, and enterprise workflows

  - `"claude-sonnet-5"`

    Efficient model for coding and agents

  - `"claude-fable-5"`

    Next generation of intelligence for the hardest knowledge work and coding problems

  - `"claude-opus-5"`

    Powerful intelligence for long-running agents and coding

  - `"claude-opus-4-8"`

    Powerful intelligence for long-running agents and coding

  - `"claude-opus-4-7"`

    Powerful intelligence for long-running agents and coding

  - `"claude-opus-4-6"`

    Powerful intelligence for long-running agents and coding

  - `"claude-sonnet-4-6"`

    Best combination of speed and intelligence

  - `"claude-haiku-4-5"`

  - `"claude-haiku-4-5-20251001"`

  - `"claude-opus-4-5"`

    **Deprecated**: Will reach end-of-life on January 22, 2027. Please migrate to claude-opus-5-5. Visit https://docs.anthropic.com/en/docs/resources/model-deprecations for more information.

    Powerful intelligence for long-running agents and coding

  - `"claude-opus-4-5-20251101"`

    **Deprecated**: Will reach end-of-life on January 22, 2027. Please migrate to claude-opus-5-5. Visit https://docs.anthropic.com/en/docs/resources/model-deprecations for more information.

    Powerful intelligence for long-running agents and coding

  - `string`

### Beta Managed Agents Model Config

- `BetaManagedAgentsModelConfig object`

  Model identifier and configuration.

  - `id: BetaManagedAgentsModel`

    The model that will power your agent.

    See [models](https://docs.anthropic.com/en/docs/models-overview) for additional details and options.

    - `"claude-opus-5-6"`

      Powerful intelligence for coding, knowledge work, and long-running agents

    - `"claude-sonnet-5-6"`

      Efficient model for coding and agents

    - `"claude-fable-5-2"`

      Built for the most ambitious work in coding, enterprise workflows, and the sciences

    - `"claude-haiku-5-5"`

      Fastest model for high-volume, real-time tasks

    - `"claude-sonnet-5-5"`

      Efficient model for coding and agents

    - `"claude-opus-5-5"`

      Powerful intelligence for coding, knowledge work, and long-running agents

    - `"claude-fable-5-1"`

      Frontier intelligence for ambitious tasks across coding, scientific discovery, and enterprise workflows

    - `"claude-sonnet-5"`

      Efficient model for coding and agents

    - `"claude-fable-5"`

      Next generation of intelligence for the hardest knowledge work and coding problems

    - `"claude-opus-5"`

      Powerful intelligence for long-running agents and coding

    - `"claude-opus-4-8"`

      Powerful intelligence for long-running agents and coding

    - `"claude-opus-4-7"`

      Powerful intelligence for long-running agents and coding

    - `"claude-opus-4-6"`

      Powerful intelligence for long-running agents and coding

    - `"claude-sonnet-4-6"`

      Best combination of speed and intelligence

    - `"claude-haiku-4-5"`

    - `"claude-haiku-4-5-20251001"`

    - `"claude-opus-4-5"`

      **Deprecated**: Will reach end-of-life on January 22, 2027. Please migrate to claude-opus-5-5. Visit https://docs.anthropic.com/en/docs/resources/model-deprecations for more information.

      Powerful intelligence for long-running agents and coding

    - `"claude-opus-4-5-20251101"`

      **Deprecated**: Will reach end-of-life on January 22, 2027. Please migrate to claude-opus-5-5. Visit https://docs.anthropic.com/en/docs/resources/model-deprecations for more information.

      Powerful intelligence for long-running agents and coding

    - `string`

  - `effort: optional BetaManagedAgentsEffortLow or BetaManagedAgentsEffortMedium or BetaManagedAgentsEffortHigh or 2 more`

    How hard Claude works on each inference call. One of `low`, `medium`, `high`, `xhigh`, `max`. Always present; resolved to the per-model default at save time when not supplied.

    - `BetaManagedAgentsEffortLow object`

      Low effort. Favors latency over reasoning depth.

      - `type: "low"`

    - `BetaManagedAgentsEffortMedium object`

      Medium effort. Balances latency and reasoning depth.

      - `type: "medium"`

    - `BetaManagedAgentsEffortHigh object`

      High effort. Favors reasoning depth.

      - `type: "high"`

    - `BetaManagedAgentsEffortXHigh object`

      Extra-high effort. Not all models accept this level.

      - `type: "xhigh"`

    - `BetaManagedAgentsEffortMax object`

      Maximum effort. Favors reasoning depth over latency.

      - `type: "max"`

  - `inference_geo: optional string`

    Geographic region for model inference. When unset, requests fall through to the workspace's default_inference_geo.

  - `speed: optional "standard" or "fast"`

    Inference speed mode. `fast` provides significantly faster output token generation at premium pricing. Defaults to `standard`. Not all models support `fast`; invalid combinations are rejected at create time.

    - `"standard"`

    - `"fast"`

### Beta Managed Agents Model Config Params

- `BetaManagedAgentsModelConfigParams object`

  An object that defines additional configuration control over model use

  - `id: BetaManagedAgentsModel`

    The model that will power your agent.

    See [models](https://docs.anthropic.com/en/docs/models-overview) for additional details and options.

    - `"claude-opus-5-6"`

      Powerful intelligence for coding, knowledge work, and long-running agents

    - `"claude-sonnet-5-6"`

      Efficient model for coding and agents

    - `"claude-fable-5-2"`

      Built for the most ambitious work in coding, enterprise workflows, and the sciences

    - `"claude-haiku-5-5"`

      Fastest model for high-volume, real-time tasks

    - `"claude-sonnet-5-5"`

      Efficient model for coding and agents

    - `"claude-opus-5-5"`

      Powerful intelligence for coding, knowledge work, and long-running agents

    - `"claude-fable-5-1"`

      Frontier intelligence for ambitious tasks across coding, scientific discovery, and enterprise workflows

    - `"claude-sonnet-5"`

      Efficient model for coding and agents

    - `"claude-fable-5"`

      Next generation of intelligence for the hardest knowledge work and coding problems

    - `"claude-opus-5"`

      Powerful intelligence for long-running agents and coding

    - `"claude-opus-4-8"`

      Powerful intelligence for long-running agents and coding

    - `"claude-opus-4-7"`

      Powerful intelligence for long-running agents and coding

    - `"claude-opus-4-6"`

      Powerful intelligence for long-running agents and coding

    - `"claude-sonnet-4-6"`

      Best combination of speed and intelligence

    - `"claude-haiku-4-5"`

    - `"claude-haiku-4-5-20251001"`

    - `"claude-opus-4-5"`

      **Deprecated**: Will reach end-of-life on January 22, 2027. Please migrate to claude-opus-5-5. Visit https://docs.anthropic.com/en/docs/resources/model-deprecations for more information.

      Powerful intelligence for long-running agents and coding

    - `"claude-opus-4-5-20251101"`

      **Deprecated**: Will reach end-of-life on January 22, 2027. Please migrate to claude-opus-5-5. Visit https://docs.anthropic.com/en/docs/resources/model-deprecations for more information.

      Powerful intelligence for long-running agents and coding

    - `string`

  - `effort: optional "low" or "medium" or "high" or 2 more or BetaManagedAgentsEffortLow or BetaManagedAgentsEffortMedium or 3 more or null`

    How hard Claude works on each inference call. Accepts a bare level string (`"high"`) or `{"type": "high"}`. On create, omitting it resolves the per-model default; on update, omitting it leaves the stored value unchanged.

    - `"low"`

      Low effort. Favors latency over reasoning depth.

    - `"medium"`

      Medium effort. Balances latency and reasoning depth.

    - `"high"`

      High effort. Favors reasoning depth.

    - `"xhigh"`

      Extra-high effort. Not all models accept this level.

    - `"max"`

      Maximum effort. Favors reasoning depth over latency.

    - `BetaManagedAgentsEffortLow object`

      Low effort. Favors latency over reasoning depth.

      - `type: "low"`

    - `BetaManagedAgentsEffortMedium object`

      Medium effort. Balances latency and reasoning depth.

      - `type: "medium"`

    - `BetaManagedAgentsEffortHigh object`

      High effort. Favors reasoning depth.

      - `type: "high"`

    - `BetaManagedAgentsEffortXHigh object`

      Extra-high effort. Not all models accept this level.

      - `type: "xhigh"`

    - `BetaManagedAgentsEffortMax object`

      Maximum effort. Favors reasoning depth over latency.

      - `type: "max"`

  - `inference_geo: optional string or null`

    Geographic region for model inference. When unset, requests fall through to the workspace's default_inference_geo. On update, `model` is whole-object replacement — omitting inference_geo clears it.

  - `speed: optional "standard" or "fast" or null`

    Inference speed mode. `fast` provides significantly faster output token generation at premium pricing. Defaults to `standard`. Not all models support `fast`; invalid combinations are rejected at create time.

    - `"standard"`

    - `"fast"`

### Beta Managed Agents Multiagent Advisor

- `BetaManagedAgentsMultiagentAdvisor = BetaManagedAgentsMultiagentAdvisorEnabled or BetaManagedAgentsMultiagentAdvisorDisabled`

  Whether the session's primary thread can consult an advisor model.

  - `BetaManagedAgentsMultiagentAdvisorEnabled object`

    The session's primary thread can consult `model` mid-turn.

    - `type: "enabled"`

    - `model: string`

      The advisor model id.

  - `BetaManagedAgentsMultiagentAdvisorDisabled object`

    The agent has no advisor.

    - `type: "disabled"`

### Beta Managed Agents Multiagent Advisor Disabled

- `BetaManagedAgentsMultiagentAdvisorDisabled object`

  The agent has no advisor.

  - `type: "disabled"`

### Beta Managed Agents Multiagent Advisor Disabled Params

- `BetaManagedAgentsMultiagentAdvisorDisabledParams object`

  The agent has no advisor.

  - `type: "disabled"`

### Beta Managed Agents Multiagent Advisor Enabled

- `BetaManagedAgentsMultiagentAdvisorEnabled object`

  The session's primary thread can consult `model` mid-turn.

  - `type: "enabled"`

  - `model: string`

    The advisor model id.

### Beta Managed Agents Multiagent Advisor Enabled Params

- `BetaManagedAgentsMultiagentAdvisorEnabledParams object`

  The session's primary thread can consult `model` mid-turn.

  - `type: "enabled"`

  - `model: string`

    A Claude model id. The model must be permitted as an advisor for this agent's model.

    minLength: 1, maxLength: 256

### Beta Managed Agents Multiagent Advisor Params

- `BetaManagedAgentsMultiagentAdvisorParams = BetaManagedAgentsMultiagentAdvisorEnabledParams or BetaManagedAgentsMultiagentAdvisorDisabledParams`

  Whether the session's primary thread can consult an advisor model.

  - `BetaManagedAgentsMultiagentAdvisorEnabledParams object`

    The session's primary thread can consult `model` mid-turn.

    - `type: "enabled"`

    - `model: string`

      A Claude model id. The model must be permitted as an advisor for this agent's model.

      minLength: 1, maxLength: 256

  - `BetaManagedAgentsMultiagentAdvisorDisabledParams object`

    The agent has no advisor.

    - `type: "disabled"`

### Beta Managed Agents Multiagent Coordinator

- `BetaManagedAgentsMultiagentCoordinator object`

  Resolved coordinator topology with a concrete agent roster.

  - `type: "coordinator"`

  - `agents: array of BetaManagedAgentsAgentReference or BetaManagedAgentsAdvisor`

    Agents the coordinator may spawn as session threads, each resolved to a specific version.

    - `BetaManagedAgentsAgentReference object`

      A resolved agent reference with a concrete version.

      - `type: "agent"`

      - `id: string`

      - `version: number`

        format: int32

    - `BetaManagedAgentsAdvisor object`

      Platform advisor roster entry: a model the session's primary thread may consult mid-turn.

      - `type: "advisor"`

      - `model: string`

        The advisor model id.

### Beta Managed Agents Multiagent Coordinator Params

- `BetaManagedAgentsMultiagentCoordinatorParams object`

  Recommendation: use `multiagent_20261001` instead of `coordinator`. A coordinator topology: the session's primary thread orchestrates work by spawning session threads, each running an agent drawn from the `agents` roster.

  - `type: "coordinator"`

  - `agents: array of BetaManagedAgentsMultiagentRosterEntryParams`

    Agents the coordinator may spawn as session threads. 1–20 entries. Each entry is an agent ID string, a versioned `{"type":"agent","id","version"}` reference, or `{"type":"self"}` to allow recursive self-invocation. Entries must reference distinct agents (after resolving `self` and string forms); at most one `self`. Referenced agents must exist, must not be archived, and must not themselves have `multiagent` set (depth limit 1).

    - `string`

    - `BetaManagedAgentsAgentParams object`

      Specification for an Agent. Provide a specific `version` or use the short-form `agent="agent_id"` for the most recent version

      - `type: "agent"`

      - `id: string`

        The `agent` ID.

        minLength: 1, maxLength: 128

      - `version: optional number`

        The specific `agent` version to use. Omit to use the latest version. Must be at least 1 if specified.

        format: int32

    - `BetaManagedAgentsMultiagentSelfParams object`

      Sentinel roster entry meaning "the agent that owns this configuration". Resolved server-side to a concrete agent reference.

      - `type: "self"`

    - `BetaManagedAgentsAdvisorParams object`

      Platform advisor roster entry: a model the session's primary thread may consult mid-turn. At most one per roster; the entry occupies the roster name `anthropic.advisor`.

      - `type: "advisor"`

      - `model: string`

        A Claude model id. The model must be permitted as an advisor for this agent's model.

        minLength: 1, maxLength: 256

### Beta Managed Agents Multiagent Inline Agents

- `BetaManagedAgentsMultiagentInlineAgents = BetaManagedAgentsMultiagentInlineAgentsEnabled or BetaManagedAgentsMultiagentInlineAgentsDisabled`

  Whether the agent can define inline agents. The agent defines an inline agent itself, in a workflow run's plan or when it spawns a session thread, and the inline agent is not saved.

  - `BetaManagedAgentsMultiagentInlineAgentsEnabled object`

    The agent can define inline agents.

    - `type: "enabled"`

  - `BetaManagedAgentsMultiagentInlineAgentsDisabled object`

    The agent cannot define inline agents.

    - `type: "disabled"`

### Beta Managed Agents Multiagent Inline Agents Disabled

- `BetaManagedAgentsMultiagentInlineAgentsDisabled object`

  The agent cannot define inline agents.

  - `type: "disabled"`

### Beta Managed Agents Multiagent Inline Agents Disabled Params

- `BetaManagedAgentsMultiagentInlineAgentsDisabledParams object`

  The agent cannot define inline agents.

  - `type: "disabled"`

### Beta Managed Agents Multiagent Inline Agents Enabled

- `BetaManagedAgentsMultiagentInlineAgentsEnabled object`

  The agent can define inline agents.

  - `type: "enabled"`

### Beta Managed Agents Multiagent Inline Agents Enabled Params

- `BetaManagedAgentsMultiagentInlineAgentsEnabledParams object`

  The agent can define inline agents.

  - `type: "enabled"`

### Beta Managed Agents Multiagent Inline Agents Params

- `BetaManagedAgentsMultiagentInlineAgentsParams = BetaManagedAgentsMultiagentInlineAgentsEnabledParams or BetaManagedAgentsMultiagentInlineAgentsDisabledParams`

  Whether the agent can define inline agents. The agent defines an inline agent itself, in a workflow run's plan or when it spawns a session thread, and the inline agent is not saved.

  - `BetaManagedAgentsMultiagentInlineAgentsEnabledParams object`

    The agent can define inline agents.

    - `type: "enabled"`

  - `BetaManagedAgentsMultiagentInlineAgentsDisabledParams object`

    The agent cannot define inline agents.

    - `type: "disabled"`

### Beta Managed Agents Multiagent Predefined Agent Params

- `BetaManagedAgentsMultiagentPredefinedAgentParams = string or BetaManagedAgentsAgentParams or BetaManagedAgentsMultiagentSelfParams`

  One agent in a `predefined_agents` list. It is an agent ID string, an `agent` reference with an optional `version`, or `self` for the agent that owns this configuration.

  - `string`

  - `BetaManagedAgentsAgentParams object`

    Specification for an Agent. Provide a specific `version` or use the short-form `agent="agent_id"` for the most recent version

    - `type: "agent"`

    - `id: string`

      The `agent` ID.

      minLength: 1, maxLength: 128

    - `version: optional number`

      The specific `agent` version to use. Omit to use the latest version. Must be at least 1 if specified.

      format: int32

  - `BetaManagedAgentsMultiagentSelfParams object`

    Sentinel roster entry meaning "the agent that owns this configuration". Resolved server-side to a concrete agent reference.

    - `type: "self"`

### Beta Managed Agents Multiagent Self Params

- `BetaManagedAgentsMultiagentSelfParams object`

  Sentinel roster entry meaning "the agent that owns this configuration". Resolved server-side to a concrete agent reference.

  - `type: "self"`

### Beta Managed Agents Multiagent Subagents

- `BetaManagedAgentsMultiagentSubagents = BetaManagedAgentsMultiagentSubagentsEnabled or BetaManagedAgentsMultiagentSubagentsDisabled`

  Whether the agent can spawn session threads.

  - `BetaManagedAgentsMultiagentSubagentsEnabled object`

    The agent can spawn session threads.

    - `type: "enabled"`

    - `inline_agents: BetaManagedAgentsMultiagentInlineAgents`

      Whether the agent can define inline agents, which are not saved, when it spawns session threads.

      - `BetaManagedAgentsMultiagentInlineAgentsEnabled object`

        The agent can define inline agents.

        - `type: "enabled"`

      - `BetaManagedAgentsMultiagentInlineAgentsDisabled object`

        The agent cannot define inline agents.

        - `type: "disabled"`

    - `predefined_agents: array of BetaManagedAgentsAgentReference`

      Predefined agents, which are saved agents that this agent can spawn as session threads, each resolved to a specific version.

      - `type: "agent"`

      - `id: string`

      - `version: number`

        format: int32

  - `BetaManagedAgentsMultiagentSubagentsDisabled object`

    The agent cannot spawn session threads.

    - `type: "disabled"`

### Beta Managed Agents Multiagent Subagents Disabled

- `BetaManagedAgentsMultiagentSubagentsDisabled object`

  The agent cannot spawn session threads.

  - `type: "disabled"`

### Beta Managed Agents Multiagent Subagents Disabled Params

- `BetaManagedAgentsMultiagentSubagentsDisabledParams object`

  The agent cannot spawn session threads.

  - `type: "disabled"`

### Beta Managed Agents Multiagent Subagents Enabled

- `BetaManagedAgentsMultiagentSubagentsEnabled object`

  The agent can spawn session threads.

  - `type: "enabled"`

  - `inline_agents: BetaManagedAgentsMultiagentInlineAgents`

    Whether the agent can define inline agents, which are not saved, when it spawns session threads.

    - `BetaManagedAgentsMultiagentInlineAgentsEnabled object`

      The agent can define inline agents.

      - `type: "enabled"`

    - `BetaManagedAgentsMultiagentInlineAgentsDisabled object`

      The agent cannot define inline agents.

      - `type: "disabled"`

  - `predefined_agents: array of BetaManagedAgentsAgentReference`

    Predefined agents, which are saved agents that this agent can spawn as session threads, each resolved to a specific version.

    - `type: "agent"`

    - `id: string`

    - `version: number`

      format: int32

### Beta Managed Agents Multiagent Subagents Enabled Params

- `BetaManagedAgentsMultiagentSubagentsEnabledParams object`

  The agent can spawn session threads. Each thread runs a predefined agent, which is a saved agent in `predefined_agents`, or an inline agent, which the agent defines when it spawns the thread and which is not saved. If `inline_agents` is disabled, `predefined_agents` must name at least one agent.

  - `type: "enabled"`

  - `inline_agents: optional BetaManagedAgentsMultiagentInlineAgentsParams or null`

    Whether the agent can define inline agents when it spawns session threads. Defaults to enabled.

    - `BetaManagedAgentsMultiagentInlineAgentsEnabledParams object`

      The agent can define inline agents.

      - `type: "enabled"`

    - `BetaManagedAgentsMultiagentInlineAgentsDisabledParams object`

      The agent cannot define inline agents.

      - `type: "disabled"`

  - `predefined_agents: optional array of BetaManagedAgentsMultiagentPredefinedAgentParams or null`

    Predefined agents that this agent can spawn as session threads. At most 20. Defaults to null. Null and an empty list both mean no predefined agents. This list is separate from `workflows.predefined_agents`, and an agent in one list is not added to the other.

    - `string`

    - `BetaManagedAgentsAgentParams object`

      Specification for an Agent. Provide a specific `version` or use the short-form `agent="agent_id"` for the most recent version

      - `type: "agent"`

      - `id: string`

        The `agent` ID.

        minLength: 1, maxLength: 128

      - `version: optional number`

        The specific `agent` version to use. Omit to use the latest version. Must be at least 1 if specified.

        format: int32

    - `BetaManagedAgentsMultiagentSelfParams object`

      Sentinel roster entry meaning "the agent that owns this configuration". Resolved server-side to a concrete agent reference.

      - `type: "self"`

### Beta Managed Agents Multiagent Subagents Params

- `BetaManagedAgentsMultiagentSubagentsParams = BetaManagedAgentsMultiagentSubagentsEnabledParams or BetaManagedAgentsMultiagentSubagentsDisabledParams`

  Whether the agent can spawn session threads.

  - `BetaManagedAgentsMultiagentSubagentsEnabledParams object`

    The agent can spawn session threads. Each thread runs a predefined agent, which is a saved agent in `predefined_agents`, or an inline agent, which the agent defines when it spawns the thread and which is not saved. If `inline_agents` is disabled, `predefined_agents` must name at least one agent.

    - `type: "enabled"`

    - `inline_agents: optional BetaManagedAgentsMultiagentInlineAgentsParams or null`

      Whether the agent can define inline agents when it spawns session threads. Defaults to enabled.

      - `BetaManagedAgentsMultiagentInlineAgentsEnabledParams object`

        The agent can define inline agents.

        - `type: "enabled"`

      - `BetaManagedAgentsMultiagentInlineAgentsDisabledParams object`

        The agent cannot define inline agents.

        - `type: "disabled"`

    - `predefined_agents: optional array of BetaManagedAgentsMultiagentPredefinedAgentParams or null`

      Predefined agents that this agent can spawn as session threads. At most 20. Defaults to null. Null and an empty list both mean no predefined agents. This list is separate from `workflows.predefined_agents`, and an agent in one list is not added to the other.

      - `string`

      - `BetaManagedAgentsAgentParams object`

        Specification for an Agent. Provide a specific `version` or use the short-form `agent="agent_id"` for the most recent version

        - `type: "agent"`

        - `id: string`

          The `agent` ID.

          minLength: 1, maxLength: 128

        - `version: optional number`

          The specific `agent` version to use. Omit to use the latest version. Must be at least 1 if specified.

          format: int32

      - `BetaManagedAgentsMultiagentSelfParams object`

        Sentinel roster entry meaning "the agent that owns this configuration". Resolved server-side to a concrete agent reference.

        - `type: "self"`

  - `BetaManagedAgentsMultiagentSubagentsDisabledParams object`

    The agent cannot spawn session threads.

    - `type: "disabled"`

### Beta Managed Agents Multiagent Workflows

- `BetaManagedAgentsMultiagentWorkflows = BetaManagedAgentsMultiagentWorkflowsEnabled or BetaManagedAgentsMultiagentWorkflowsDisabled`

  Whether the agent can start workflow runs.

  - `BetaManagedAgentsMultiagentWorkflowsEnabled object`

    The agent can start workflow runs.

    - `type: "enabled"`

    - `inline_agents: BetaManagedAgentsMultiagentInlineAgents`

      Whether a run's plan can define inline agents, which are not saved.

      - `BetaManagedAgentsMultiagentInlineAgentsEnabled object`

        The agent can define inline agents.

        - `type: "enabled"`

      - `BetaManagedAgentsMultiagentInlineAgentsDisabled object`

        The agent cannot define inline agents.

        - `type: "disabled"`

    - `predefined_agents: array of BetaManagedAgentsAgentReference`

      Predefined agents, which are saved agents that a run's plan can use, each resolved to a specific version.

      - `type: "agent"`

      - `id: string`

      - `version: number`

        format: int32

  - `BetaManagedAgentsMultiagentWorkflowsDisabled object`

    The agent cannot start workflow runs.

    - `type: "disabled"`

### Beta Managed Agents Multiagent Workflows Disabled

- `BetaManagedAgentsMultiagentWorkflowsDisabled object`

  The agent cannot start workflow runs.

  - `type: "disabled"`

### Beta Managed Agents Multiagent Workflows Disabled Params

- `BetaManagedAgentsMultiagentWorkflowsDisabledParams object`

  The agent cannot start workflow runs.

  - `type: "disabled"`

### Beta Managed Agents Multiagent Workflows Enabled

- `BetaManagedAgentsMultiagentWorkflowsEnabled object`

  The agent can start workflow runs.

  - `type: "enabled"`

  - `inline_agents: BetaManagedAgentsMultiagentInlineAgents`

    Whether a run's plan can define inline agents, which are not saved.

    - `BetaManagedAgentsMultiagentInlineAgentsEnabled object`

      The agent can define inline agents.

      - `type: "enabled"`

    - `BetaManagedAgentsMultiagentInlineAgentsDisabled object`

      The agent cannot define inline agents.

      - `type: "disabled"`

  - `predefined_agents: array of BetaManagedAgentsAgentReference`

    Predefined agents, which are saved agents that a run's plan can use, each resolved to a specific version.

    - `type: "agent"`

    - `id: string`

    - `version: number`

      format: int32

### Beta Managed Agents Multiagent Workflows Enabled Params

- `BetaManagedAgentsMultiagentWorkflowsEnabledParams object`

  The agent can start workflow runs. Each run follows a plan, a program that the agent writes. A plan can use predefined agents, which are the saved agents in `predefined_agents`, and inline agents, which it defines itself and which are not saved. If `inline_agents` is disabled, `predefined_agents` must name at least one agent.

  - `type: "enabled"`

  - `inline_agents: optional BetaManagedAgentsMultiagentInlineAgentsParams or null`

    Whether a run's plan can define inline agents. Defaults to enabled.

    - `BetaManagedAgentsMultiagentInlineAgentsEnabledParams object`

      The agent can define inline agents.

      - `type: "enabled"`

    - `BetaManagedAgentsMultiagentInlineAgentsDisabledParams object`

      The agent cannot define inline agents.

      - `type: "disabled"`

  - `predefined_agents: optional array of BetaManagedAgentsMultiagentPredefinedAgentParams or null`

    Predefined agents that a run's plan can use. At most 20. Defaults to null. Null and an empty list both mean no predefined agents. This list is separate from `subagents.predefined_agents`, and an agent in one list is not added to the other.

    - `string`

    - `BetaManagedAgentsAgentParams object`

      Specification for an Agent. Provide a specific `version` or use the short-form `agent="agent_id"` for the most recent version

      - `type: "agent"`

      - `id: string`

        The `agent` ID.

        minLength: 1, maxLength: 128

      - `version: optional number`

        The specific `agent` version to use. Omit to use the latest version. Must be at least 1 if specified.

        format: int32

    - `BetaManagedAgentsMultiagentSelfParams object`

      Sentinel roster entry meaning "the agent that owns this configuration". Resolved server-side to a concrete agent reference.

      - `type: "self"`

### Beta Managed Agents Multiagent Workflows Params

- `BetaManagedAgentsMultiagentWorkflowsParams = BetaManagedAgentsMultiagentWorkflowsEnabledParams or BetaManagedAgentsMultiagentWorkflowsDisabledParams`

  Whether the agent can start workflow runs.

  - `BetaManagedAgentsMultiagentWorkflowsEnabledParams object`

    The agent can start workflow runs. Each run follows a plan, a program that the agent writes. A plan can use predefined agents, which are the saved agents in `predefined_agents`, and inline agents, which it defines itself and which are not saved. If `inline_agents` is disabled, `predefined_agents` must name at least one agent.

    - `type: "enabled"`

    - `inline_agents: optional BetaManagedAgentsMultiagentInlineAgentsParams or null`

      Whether a run's plan can define inline agents. Defaults to enabled.

      - `BetaManagedAgentsMultiagentInlineAgentsEnabledParams object`

        The agent can define inline agents.

        - `type: "enabled"`

      - `BetaManagedAgentsMultiagentInlineAgentsDisabledParams object`

        The agent cannot define inline agents.

        - `type: "disabled"`

    - `predefined_agents: optional array of BetaManagedAgentsMultiagentPredefinedAgentParams or null`

      Predefined agents that a run's plan can use. At most 20. Defaults to null. Null and an empty list both mean no predefined agents. This list is separate from `subagents.predefined_agents`, and an agent in one list is not added to the other.

      - `string`

      - `BetaManagedAgentsAgentParams object`

        Specification for an Agent. Provide a specific `version` or use the short-form `agent="agent_id"` for the most recent version

        - `type: "agent"`

        - `id: string`

          The `agent` ID.

          minLength: 1, maxLength: 128

        - `version: optional number`

          The specific `agent` version to use. Omit to use the latest version. Must be at least 1 if specified.

          format: int32

      - `BetaManagedAgentsMultiagentSelfParams object`

        Sentinel roster entry meaning "the agent that owns this configuration". Resolved server-side to a concrete agent reference.

        - `type: "self"`

  - `BetaManagedAgentsMultiagentWorkflowsDisabledParams object`

    The agent cannot start workflow runs.

    - `type: "disabled"`

### Beta Managed Agents Multiagent20261001

- `BetaManagedAgentsMultiagent20261001 object`

  Resolved multiagent configuration with three members, each enabled or disabled on its own.

  - `type: "multiagent_20261001"`

  - `advisor: BetaManagedAgentsMultiagentAdvisor`

    Whether the session's primary thread can consult an advisor model.

    - `BetaManagedAgentsMultiagentAdvisorEnabled object`

      The session's primary thread can consult `model` mid-turn.

      - `type: "enabled"`

      - `model: string`

        The advisor model id.

    - `BetaManagedAgentsMultiagentAdvisorDisabled object`

      The agent has no advisor.

      - `type: "disabled"`

  - `subagents: BetaManagedAgentsMultiagentSubagents`

    Whether the agent can spawn session threads.

    - `BetaManagedAgentsMultiagentSubagentsEnabled object`

      The agent can spawn session threads.

      - `type: "enabled"`

      - `inline_agents: BetaManagedAgentsMultiagentInlineAgents`

        Whether the agent can define inline agents, which are not saved, when it spawns session threads.

        - `BetaManagedAgentsMultiagentInlineAgentsEnabled object`

          The agent can define inline agents.

          - `type: "enabled"`

        - `BetaManagedAgentsMultiagentInlineAgentsDisabled object`

          The agent cannot define inline agents.

          - `type: "disabled"`

      - `predefined_agents: array of BetaManagedAgentsAgentReference`

        Predefined agents, which are saved agents that this agent can spawn as session threads, each resolved to a specific version.

        - `type: "agent"`

        - `id: string`

        - `version: number`

          format: int32

    - `BetaManagedAgentsMultiagentSubagentsDisabled object`

      The agent cannot spawn session threads.

      - `type: "disabled"`

  - `workflows: BetaManagedAgentsMultiagentWorkflows`

    Whether the agent can start workflow runs.

    - `BetaManagedAgentsMultiagentWorkflowsEnabled object`

      The agent can start workflow runs.

      - `type: "enabled"`

      - `inline_agents: BetaManagedAgentsMultiagentInlineAgents`

        Whether a run's plan can define inline agents, which are not saved.

      - `predefined_agents: array of BetaManagedAgentsAgentReference`

        Predefined agents, which are saved agents that a run's plan can use, each resolved to a specific version.

        - `type: "agent"`

        - `id: string`

        - `version: number`

          format: int32

    - `BetaManagedAgentsMultiagentWorkflowsDisabled object`

      The agent cannot start workflow runs.

      - `type: "disabled"`

### Beta Managed Agents Multiagent20261001 Params

- `BetaManagedAgentsMultiagent20261001Params object`

  Multiagent configuration with three members, each enabled or disabled on its own. On an update, if the agent's stored `multiagent` also has type `multiagent_20261001`, this configuration is merged into the stored one, level by level, instead of replacing it. A key that the update omits keeps its stored value. A key sent as null takes its default, on create as well, so `"workflows": null` enables workflows. An object sent with a `type` other than the stored one replaces the stored object, and the keys that it omits take their defaults. A `predefined_agents` list that is sent replaces the stored list. Every object that is sent needs its `type`, and an enabled `advisor` needs its `model`. Other validation applies to the merged result.

  - `type: "multiagent_20261001"`

  - `advisor: optional BetaManagedAgentsMultiagentAdvisorParams or null`

    Whether the session's primary thread can consult an advisor model. Defaults to disabled.

    - `BetaManagedAgentsMultiagentAdvisorEnabledParams object`

      The session's primary thread can consult `model` mid-turn.

      - `type: "enabled"`

      - `model: string`

        A Claude model id. The model must be permitted as an advisor for this agent's model.

        minLength: 1, maxLength: 256

    - `BetaManagedAgentsMultiagentAdvisorDisabledParams object`

      The agent has no advisor.

      - `type: "disabled"`

  - `subagents: optional BetaManagedAgentsMultiagentSubagentsParams or null`

    Whether the agent can spawn session threads. Defaults to enabled.

    - `BetaManagedAgentsMultiagentSubagentsEnabledParams object`

      The agent can spawn session threads. Each thread runs a predefined agent, which is a saved agent in `predefined_agents`, or an inline agent, which the agent defines when it spawns the thread and which is not saved. If `inline_agents` is disabled, `predefined_agents` must name at least one agent.

      - `type: "enabled"`

      - `inline_agents: optional BetaManagedAgentsMultiagentInlineAgentsParams or null`

        Whether the agent can define inline agents when it spawns session threads. Defaults to enabled.

        - `BetaManagedAgentsMultiagentInlineAgentsEnabledParams object`

          The agent can define inline agents.

          - `type: "enabled"`

        - `BetaManagedAgentsMultiagentInlineAgentsDisabledParams object`

          The agent cannot define inline agents.

          - `type: "disabled"`

      - `predefined_agents: optional array of BetaManagedAgentsMultiagentPredefinedAgentParams or null`

        Predefined agents that this agent can spawn as session threads. At most 20. Defaults to null. Null and an empty list both mean no predefined agents. This list is separate from `workflows.predefined_agents`, and an agent in one list is not added to the other.

        - `string`

        - `BetaManagedAgentsAgentParams object`

          Specification for an Agent. Provide a specific `version` or use the short-form `agent="agent_id"` for the most recent version

          - `type: "agent"`

          - `id: string`

            The `agent` ID.

            minLength: 1, maxLength: 128

          - `version: optional number`

            The specific `agent` version to use. Omit to use the latest version. Must be at least 1 if specified.

            format: int32

        - `BetaManagedAgentsMultiagentSelfParams object`

          Sentinel roster entry meaning "the agent that owns this configuration". Resolved server-side to a concrete agent reference.

          - `type: "self"`

    - `BetaManagedAgentsMultiagentSubagentsDisabledParams object`

      The agent cannot spawn session threads.

      - `type: "disabled"`

  - `workflows: optional BetaManagedAgentsMultiagentWorkflowsParams or null`

    Whether the agent can start workflow runs. Defaults to enabled.

    - `BetaManagedAgentsMultiagentWorkflowsEnabledParams object`

      The agent can start workflow runs. Each run follows a plan, a program that the agent writes. A plan can use predefined agents, which are the saved agents in `predefined_agents`, and inline agents, which it defines itself and which are not saved. If `inline_agents` is disabled, `predefined_agents` must name at least one agent.

      - `type: "enabled"`

      - `inline_agents: optional BetaManagedAgentsMultiagentInlineAgentsParams or null`

        Whether a run's plan can define inline agents. Defaults to enabled.

      - `predefined_agents: optional array of BetaManagedAgentsMultiagentPredefinedAgentParams or null`

        Predefined agents that a run's plan can use. At most 20. Defaults to null. Null and an empty list both mean no predefined agents. This list is separate from `subagents.predefined_agents`, and an agent in one list is not added to the other.

        - `string`

        - `BetaManagedAgentsAgentParams object`

          Specification for an Agent. Provide a specific `version` or use the short-form `agent="agent_id"` for the most recent version

        - `BetaManagedAgentsMultiagentSelfParams object`

          Sentinel roster entry meaning "the agent that owns this configuration". Resolved server-side to a concrete agent reference.

    - `BetaManagedAgentsMultiagentWorkflowsDisabledParams object`

      The agent cannot start workflow runs.

      - `type: "disabled"`

### Beta Managed Agents Read Tool Config

- `BetaManagedAgentsReadToolConfig object`

  Configuration for the read tool.

  - `type: "read"`

  - `enabled: boolean`

  - `name: "read"`

  - `permission_policy: BetaManagedAgentsAlwaysAllowPolicy or BetaManagedAgentsAlwaysAskPolicy or BetaManagedAgentsAutoPolicy`

    Permission policy for tool execution.

    - `BetaManagedAgentsAlwaysAllowPolicy object`

      Tool calls are automatically approved without user confirmation.

      - `type: "always_allow"`

    - `BetaManagedAgentsAlwaysAskPolicy object`

      Tool calls require user confirmation before execution.

      - `type: "always_ask"`

    - `BetaManagedAgentsAutoPolicy object`

      The server decides each tool call individually: it judges, from the tool, its input, and the session content so far, whether the call is safe to execute or high-risk, and evaluates it to allow when judged safe and to deny when judged high-risk. A call the server cannot reach a judgement on evaluates to ask, or for some causes to deny, for example when the organization is out of credits or has reached a spend limit.

      - `type: "auto"`

### Beta Managed Agents Read Tool Config Params

- `BetaManagedAgentsReadToolConfigParams object`

  Configuration override for the read tool.

  - `type: optional "read"`

  - `name: "read"`

    Must be "read".

  - `enabled: optional boolean or null`

    Whether this tool is enabled and available to Claude. Overrides the default_config setting.

  - `permission_policy: optional BetaManagedAgentsAlwaysAllowPolicy or BetaManagedAgentsAlwaysAskPolicy or BetaManagedAgentsAutoPolicy or null`

    Permission policy for this tool. Controls whether tool calls are auto-approved or require confirmation.

    - `BetaManagedAgentsAlwaysAllowPolicy object`

      Tool calls are automatically approved without user confirmation.

      - `type: "always_allow"`

    - `BetaManagedAgentsAlwaysAskPolicy object`

      Tool calls require user confirmation before execution.

      - `type: "always_ask"`

    - `BetaManagedAgentsAutoPolicy object`

      The server decides each tool call individually: it judges, from the tool, its input, and the session content so far, whether the call is safe to execute or high-risk, and evaluates it to allow when judged safe and to deny when judged high-risk. A call the server cannot reach a judgement on evaluates to ask, or for some causes to deny, for example when the organization is out of credits or has reached a spend limit.

      - `type: "auto"`

### Beta Managed Agents Service Account Execution Identity

- `BetaManagedAgentsServiceAccountExecutionIdentity object`

  The Anthropic-managed service account as returned in API responses.

  - `type: "service_account"`

### Beta Managed Agents Service Account Execution Identity Params

- `BetaManagedAgentsServiceAccountExecutionIdentityParams object`

  The Anthropic-managed service account — the default execution principal. Carries no identifier.

  - `type: "service_account"`

### Beta Managed Agents Session Thread Agent

- `BetaManagedAgentsSessionThreadAgent object`

  Resolved `agent` definition for a single `session_thread`. Snapshot of the agent at thread creation time. The multiagent roster is not repeated here; read it from `Session.agent`.

  - `type: "agent"`

  - `id: string`

  - `description: string or null`

  - `execution_identity: BetaManagedAgentsExecutionIdentity`

    Execution principal snapshotted from the agent at session creation. Always present; `{"type": "service_account"}` when runs carry no customer-named principal.

    - `BetaManagedAgentsAWSRoleExecutionIdentity object`

      An AWS IAM role principal as returned in API responses.

      - `type: "aws_role"`

      - `role_arn: string`

        The IAM role's ARN.

    - `BetaManagedAgentsServiceAccountExecutionIdentity object`

      The Anthropic-managed service account as returned in API responses.

      - `type: "service_account"`

  - `mcp_servers: array of BetaManagedAgentsMCPServerURLDefinition`

    - `type: "url"`

    - `name: string`

    - `url: string`

  - `model: BetaManagedAgentsModelConfig`

    Model identifier and configuration.

    - `id: BetaManagedAgentsModel`

      The model that will power your agent.

      See [models](https://docs.anthropic.com/en/docs/models-overview) for additional details and options.

      - `"claude-opus-5-6"`

        Powerful intelligence for coding, knowledge work, and long-running agents

      - `"claude-sonnet-5-6"`

        Efficient model for coding and agents

      - `"claude-fable-5-2"`

        Built for the most ambitious work in coding, enterprise workflows, and the sciences

      - `"claude-haiku-5-5"`

        Fastest model for high-volume, real-time tasks

      - `"claude-sonnet-5-5"`

        Efficient model for coding and agents

      - `"claude-opus-5-5"`

        Powerful intelligence for coding, knowledge work, and long-running agents

      - `"claude-fable-5-1"`

        Frontier intelligence for ambitious tasks across coding, scientific discovery, and enterprise workflows

      - `"claude-sonnet-5"`

        Efficient model for coding and agents

      - `"claude-fable-5"`

        Next generation of intelligence for the hardest knowledge work and coding problems

      - `"claude-opus-5"`

        Powerful intelligence for long-running agents and coding

      - `"claude-opus-4-8"`

        Powerful intelligence for long-running agents and coding

      - `"claude-opus-4-7"`

        Powerful intelligence for long-running agents and coding

      - `"claude-opus-4-6"`

        Powerful intelligence for long-running agents and coding

      - `"claude-sonnet-4-6"`

        Best combination of speed and intelligence

      - `"claude-haiku-4-5"`

      - `"claude-haiku-4-5-20251001"`

      - `"claude-opus-4-5"`

        **Deprecated**: Will reach end-of-life on January 22, 2027. Please migrate to claude-opus-5-5. Visit https://docs.anthropic.com/en/docs/resources/model-deprecations for more information.

        Powerful intelligence for long-running agents and coding

      - `"claude-opus-4-5-20251101"`

        **Deprecated**: Will reach end-of-life on January 22, 2027. Please migrate to claude-opus-5-5. Visit https://docs.anthropic.com/en/docs/resources/model-deprecations for more information.

        Powerful intelligence for long-running agents and coding

      - `string`

    - `effort: optional BetaManagedAgentsEffortLow or BetaManagedAgentsEffortMedium or BetaManagedAgentsEffortHigh or 2 more`

      How hard Claude works on each inference call. One of `low`, `medium`, `high`, `xhigh`, `max`. Always present; resolved to the per-model default at save time when not supplied.

      - `BetaManagedAgentsEffortLow object`

        Low effort. Favors latency over reasoning depth.

        - `type: "low"`

      - `BetaManagedAgentsEffortMedium object`

        Medium effort. Balances latency and reasoning depth.

        - `type: "medium"`

      - `BetaManagedAgentsEffortHigh object`

        High effort. Favors reasoning depth.

        - `type: "high"`

      - `BetaManagedAgentsEffortXHigh object`

        Extra-high effort. Not all models accept this level.

        - `type: "xhigh"`

      - `BetaManagedAgentsEffortMax object`

        Maximum effort. Favors reasoning depth over latency.

        - `type: "max"`

    - `inference_geo: optional string`

      Geographic region for model inference. When unset, requests fall through to the workspace's default_inference_geo.

    - `speed: optional "standard" or "fast"`

      Inference speed mode. `fast` provides significantly faster output token generation at premium pricing. Defaults to `standard`. Not all models support `fast`; invalid combinations are rejected at create time.

      - `"standard"`

      - `"fast"`

  - `name: string`

  - `skills: array of BetaManagedAgentsAnthropicSkill or BetaManagedAgentsCustomSkill`

    - `BetaManagedAgentsAnthropicSkill object`

      A resolved Anthropic-managed skill.

      - `type: "anthropic"`

      - `skill_id: string`

      - `version: string`

    - `BetaManagedAgentsCustomSkill object`

      A resolved user-created custom skill.

      - `type: "custom"`

      - `skill_id: string`

      - `version: string`

  - `system: string or null`

  - `tools: array of BetaManagedAgentsAgentToolset20260401 or BetaManagedAgentsMCPToolset or BetaManagedAgentsCustomTool`

    - `BetaManagedAgentsAgentToolset20260401 object`

      - `type: "agent_toolset_20260401"`

      - `configs: array of BetaManagedAgentsAgentToolConfig`

        - `BetaManagedAgentsBashToolConfig object`

          Configuration for the bash tool.

          - `type: "bash"`

          - `enabled: boolean`

          - `name: "bash"`

          - `permission_policy: BetaManagedAgentsAlwaysAllowPolicy or BetaManagedAgentsAlwaysAskPolicy or BetaManagedAgentsAutoPolicy`

            Permission policy for tool execution.

            - `BetaManagedAgentsAlwaysAllowPolicy object`

              Tool calls are automatically approved without user confirmation.

              - `type: "always_allow"`

            - `BetaManagedAgentsAlwaysAskPolicy object`

              Tool calls require user confirmation before execution.

              - `type: "always_ask"`

            - `BetaManagedAgentsAutoPolicy object`

              The server decides each tool call individually: it judges, from the tool, its input, and the session content so far, whether the call is safe to execute or high-risk, and evaluates it to allow when judged safe and to deny when judged high-risk. A call the server cannot reach a judgement on evaluates to ask, or for some causes to deny, for example when the organization is out of credits or has reached a spend limit.

              - `type: "auto"`

        - `BetaManagedAgentsEditToolConfig object`

          Configuration for the edit tool.

          - `type: "edit"`

          - `enabled: boolean`

          - `name: "edit"`

          - `permission_policy: BetaManagedAgentsAlwaysAllowPolicy or BetaManagedAgentsAlwaysAskPolicy or BetaManagedAgentsAutoPolicy`

            Permission policy for tool execution.

            - `BetaManagedAgentsAlwaysAllowPolicy object`

              Tool calls are automatically approved without user confirmation.

            - `BetaManagedAgentsAlwaysAskPolicy object`

              Tool calls require user confirmation before execution.

            - `BetaManagedAgentsAutoPolicy object`

              The server decides each tool call individually: it judges, from the tool, its input, and the session content so far, whether the call is safe to execute or high-risk, and evaluates it to allow when judged safe and to deny when judged high-risk. A call the server cannot reach a judgement on evaluates to ask, or for some causes to deny, for example when the organization is out of credits or has reached a spend limit.

        - `BetaManagedAgentsReadToolConfig object`

          Configuration for the read tool.

          - `type: "read"`

          - `enabled: boolean`

          - `name: "read"`

          - `permission_policy: BetaManagedAgentsAlwaysAllowPolicy or BetaManagedAgentsAlwaysAskPolicy or BetaManagedAgentsAutoPolicy`

            Permission policy for tool execution.

            - `BetaManagedAgentsAlwaysAllowPolicy object`

              Tool calls are automatically approved without user confirmation.

            - `BetaManagedAgentsAlwaysAskPolicy object`

              Tool calls require user confirmation before execution.

            - `BetaManagedAgentsAutoPolicy object`

              The server decides each tool call individually: it judges, from the tool, its input, and the session content so far, whether the call is safe to execute or high-risk, and evaluates it to allow when judged safe and to deny when judged high-risk. A call the server cannot reach a judgement on evaluates to ask, or for some causes to deny, for example when the organization is out of credits or has reached a spend limit.

        - `BetaManagedAgentsWriteToolConfig object`

          Configuration for the write tool.

          - `type: "write"`

          - `enabled: boolean`

          - `name: "write"`

          - `permission_policy: BetaManagedAgentsAlwaysAllowPolicy or BetaManagedAgentsAlwaysAskPolicy or BetaManagedAgentsAutoPolicy`

            Permission policy for tool execution.

            - `BetaManagedAgentsAlwaysAllowPolicy object`

              Tool calls are automatically approved without user confirmation.

            - `BetaManagedAgentsAlwaysAskPolicy object`

              Tool calls require user confirmation before execution.

            - `BetaManagedAgentsAutoPolicy object`

              The server decides each tool call individually: it judges, from the tool, its input, and the session content so far, whether the call is safe to execute or high-risk, and evaluates it to allow when judged safe and to deny when judged high-risk. A call the server cannot reach a judgement on evaluates to ask, or for some causes to deny, for example when the organization is out of credits or has reached a spend limit.

        - `BetaManagedAgentsGlobToolConfig object`

          Configuration for the glob tool.

          - `type: "glob"`

          - `enabled: boolean`

          - `name: "glob"`

          - `permission_policy: BetaManagedAgentsAlwaysAllowPolicy or BetaManagedAgentsAlwaysAskPolicy or BetaManagedAgentsAutoPolicy`

            Permission policy for tool execution.

            - `BetaManagedAgentsAlwaysAllowPolicy object`

              Tool calls are automatically approved without user confirmation.

            - `BetaManagedAgentsAlwaysAskPolicy object`

              Tool calls require user confirmation before execution.

            - `BetaManagedAgentsAutoPolicy object`

              The server decides each tool call individually: it judges, from the tool, its input, and the session content so far, whether the call is safe to execute or high-risk, and evaluates it to allow when judged safe and to deny when judged high-risk. A call the server cannot reach a judgement on evaluates to ask, or for some causes to deny, for example when the organization is out of credits or has reached a spend limit.

        - `BetaManagedAgentsGrepToolConfig object`

          Configuration for the grep tool.

          - `type: "grep"`

          - `enabled: boolean`

          - `name: "grep"`

          - `permission_policy: BetaManagedAgentsAlwaysAllowPolicy or BetaManagedAgentsAlwaysAskPolicy or BetaManagedAgentsAutoPolicy`

            Permission policy for tool execution.

            - `BetaManagedAgentsAlwaysAllowPolicy object`

              Tool calls are automatically approved without user confirmation.

            - `BetaManagedAgentsAlwaysAskPolicy object`

              Tool calls require user confirmation before execution.

            - `BetaManagedAgentsAutoPolicy object`

              The server decides each tool call individually: it judges, from the tool, its input, and the session content so far, whether the call is safe to execute or high-risk, and evaluates it to allow when judged safe and to deny when judged high-risk. A call the server cannot reach a judgement on evaluates to ask, or for some causes to deny, for example when the organization is out of credits or has reached a spend limit.

        - `BetaManagedAgentsWebFetchToolConfig object`

          Configuration for the web_fetch tool.

          - `type: "web_fetch"`

          - `enabled: boolean`

          - `name: "web_fetch"`

          - `permission_policy: BetaManagedAgentsAlwaysAllowPolicy or BetaManagedAgentsAlwaysAskPolicy or BetaManagedAgentsAutoPolicy`

            Permission policy for tool execution.

            - `BetaManagedAgentsAlwaysAllowPolicy object`

              Tool calls are automatically approved without user confirmation.

            - `BetaManagedAgentsAlwaysAskPolicy object`

              Tool calls require user confirmation before execution.

            - `BetaManagedAgentsAutoPolicy object`

              The server decides each tool call individually: it judges, from the tool, its input, and the session content so far, whether the call is safe to execute or high-risk, and evaluates it to allow when judged safe and to deny when judged high-risk. A call the server cannot reach a judgement on evaluates to ask, or for some causes to deny, for example when the organization is out of credits or has reached a spend limit.

          - `url_sources: BetaManagedAgentsWebFetchURLSources or null`

            Which sources contribute URLs the tool may fetch, always in the object form. Null when not set, which allows every source.

            - `client_tool_results: BetaManagedAgentsWebFetchURLSourceToolFilter or null`

              Which custom tools' results contribute URLs that may be fetched. Null when not set, which allows every custom tool's results.

              - `BetaManagedAgentsWebFetchURLSourceAll object`

                Every URL from this source may be fetched. This is the default.

                - `type: "all"`

              - `BetaManagedAgentsWebFetchURLSourceNone object`

                This source contributes no URLs that may be fetched.

                - `type: "none"`

              - `BetaManagedAgentsWebFetchURLSourceOnly object`

                Only the named tools' results contribute URLs that may be fetched.

                - `type: "only"`

                - `tools: array of BetaManagedAgentsWebFetchURLSourceToolReference`

                  The tools whose results contribute. Between 1 and 128 entries, each with a different name. An empty list is rejected; use "none" to allow no tool's results.

                  - `type: "tool_reference"`

                    Must be "tool_reference".

                  - `name: string`

                    Name of the tool. Compared exactly, so upper and lower case letters are different.

                    minLength: 1, maxLength: 128

              - `BetaManagedAgentsWebFetchURLSourceExcept object`

                Every tool's results contribute URLs that may be fetched, except the named tools' results.

                - `type: "except"`

                - `tools: array of BetaManagedAgentsWebFetchURLSourceToolReference`

                  The tools whose results do not contribute. Between 1 and 128 entries, each with a different name. An empty list is rejected; use "all" to leave out no tool's results.

                  - `type: "tool_reference"`

                    Must be "tool_reference".

                  - `name: string`

                    Name of the tool. Compared exactly, so upper and lower case letters are different.

                    minLength: 1, maxLength: 128

            - `server_tool_results: BetaManagedAgentsWebFetchURLSourceToolFilter or null`

              Which of the web_search and web_fetch tools' results contribute URLs that may be fetched. Null when not set, which allows both.

            - `user_input: BetaManagedAgentsWebFetchURLSourceUserInput or null`

              Whether URLs in the text of user messages may be fetched. Null when not set, which allows them.

              - `BetaManagedAgentsWebFetchURLSourceAll object`

                Every URL from this source may be fetched. This is the default.

              - `BetaManagedAgentsWebFetchURLSourceNone object`

                This source contributes no URLs that may be fetched.

          - `allowed_domains: optional array of string`

          - `blocked_domains: optional array of string`

          - `max_content_tokens: optional number or null`

            format: int32

        - `BetaManagedAgentsWebSearchToolConfig object`

          Configuration for the web_search tool.

          - `type: "web_search"`

          - `enabled: boolean`

          - `name: "web_search"`

          - `permission_policy: BetaManagedAgentsAlwaysAllowPolicy or BetaManagedAgentsAlwaysAskPolicy or BetaManagedAgentsAutoPolicy`

            Permission policy for tool execution.

            - `BetaManagedAgentsAlwaysAllowPolicy object`

              Tool calls are automatically approved without user confirmation.

            - `BetaManagedAgentsAlwaysAskPolicy object`

              Tool calls require user confirmation before execution.

            - `BetaManagedAgentsAutoPolicy object`

              The server decides each tool call individually: it judges, from the tool, its input, and the session content so far, whether the call is safe to execute or high-risk, and evaluates it to allow when judged safe and to deny when judged high-risk. A call the server cannot reach a judgement on evaluates to ask, or for some causes to deny, for example when the organization is out of credits or has reached a spend limit.

          - `allowed_domains: optional array of string`

          - `blocked_domains: optional array of string`

          - `user_location: optional BetaManagedAgentsUserLocation or null`

            Approximate user location for search result localization.

            - `type: "approximate"`

              Location precision. Only "approximate" is supported.

            - `city: optional string or null`

              City name.

              minLength: 1, maxLength: 255

            - `country: optional string or null`

              Two-letter ISO 3166-1 country code, uppercase.

              pattern: ^[A-Z]{2}$

            - `region: optional string or null`

              Region or state name.

              minLength: 1, maxLength: 255

            - `timezone: optional string or null`

              IANA timezone identifier, e.g. "America/Los_Angeles".

              minLength: 1, maxLength: 255

      - `default_config: BetaManagedAgentsAgentToolsetDefaultConfig`

        Resolved default configuration for agent tools.

        - `enabled: boolean`

        - `permission_policy: BetaManagedAgentsAlwaysAllowPolicy or BetaManagedAgentsAlwaysAskPolicy or BetaManagedAgentsAutoPolicy`

          Permission policy for tool execution.

          - `BetaManagedAgentsAlwaysAllowPolicy object`

            Tool calls are automatically approved without user confirmation.

          - `BetaManagedAgentsAlwaysAskPolicy object`

            Tool calls require user confirmation before execution.

          - `BetaManagedAgentsAutoPolicy object`

            The server decides each tool call individually: it judges, from the tool, its input, and the session content so far, whether the call is safe to execute or high-risk, and evaluates it to allow when judged safe and to deny when judged high-risk. A call the server cannot reach a judgement on evaluates to ask, or for some causes to deny, for example when the organization is out of credits or has reached a spend limit.

    - `BetaManagedAgentsMCPToolset object`

      - `type: "mcp_toolset"`

      - `configs: array of BetaManagedAgentsMCPToolConfig`

        - `enabled: boolean`

        - `name: string`

        - `permission_policy: BetaManagedAgentsAlwaysAllowPolicy or BetaManagedAgentsAlwaysAskPolicy or BetaManagedAgentsAutoPolicy`

          Permission policy for tool execution.

          - `BetaManagedAgentsAlwaysAllowPolicy object`

            Tool calls are automatically approved without user confirmation.

          - `BetaManagedAgentsAlwaysAskPolicy object`

            Tool calls require user confirmation before execution.

          - `BetaManagedAgentsAutoPolicy object`

            The server decides each tool call individually: it judges, from the tool, its input, and the session content so far, whether the call is safe to execute or high-risk, and evaluates it to allow when judged safe and to deny when judged high-risk. A call the server cannot reach a judgement on evaluates to ask, or for some causes to deny, for example when the organization is out of credits or has reached a spend limit.

      - `default_config: BetaManagedAgentsMCPToolsetDefaultConfig`

        Resolved default configuration for all tools from an MCP server.

        - `enabled: boolean`

        - `permission_policy: BetaManagedAgentsAlwaysAllowPolicy or BetaManagedAgentsAlwaysAskPolicy or BetaManagedAgentsAutoPolicy`

          Permission policy for tool execution.

          - `BetaManagedAgentsAlwaysAllowPolicy object`

            Tool calls are automatically approved without user confirmation.

          - `BetaManagedAgentsAlwaysAskPolicy object`

            Tool calls require user confirmation before execution.

          - `BetaManagedAgentsAutoPolicy object`

            The server decides each tool call individually: it judges, from the tool, its input, and the session content so far, whether the call is safe to execute or high-risk, and evaluates it to allow when judged safe and to deny when judged high-risk. A call the server cannot reach a judgement on evaluates to ask, or for some causes to deny, for example when the organization is out of credits or has reached a spend limit.

      - `mcp_server_name: string`

    - `BetaManagedAgentsCustomTool object`

      A custom tool as returned in API responses.

      - `type: "custom"`

      - `description: string`

      - `input_schema: BetaManagedAgentsCustomToolInputSchema`

        JSON Schema for custom tool input parameters.

        - `type: "object"`

        - `properties: optional map[unknown] or null`

        - `required: optional array of string or null`

      - `name: string`

      - `permission_policy: optional BetaManagedAgentsAlwaysAllowPolicy or BetaManagedAgentsAlwaysAskPolicy or BetaManagedAgentsAutoPolicy`

        Permission policy for this tool. Can be absent when none was set, which means always_allow.

        - `BetaManagedAgentsAlwaysAllowPolicy object`

          Tool calls are automatically approved without user confirmation.

        - `BetaManagedAgentsAlwaysAskPolicy object`

          Tool calls require user confirmation before execution.

        - `BetaManagedAgentsAutoPolicy object`

          The server decides each tool call individually: it judges, from the tool, its input, and the session content so far, whether the call is safe to execute or high-risk, and evaluates it to allow when judged safe and to deny when judged high-risk. A call the server cannot reach a judgement on evaluates to ask, or for some causes to deny, for example when the organization is out of credits or has reached a spend limit.

  - `version: number`

    format: int32

### Beta Managed Agents Skill Params

- `BetaManagedAgentsSkillParams = BetaManagedAgentsAnthropicSkillParams or BetaManagedAgentsCustomSkillParams`

  Skill to load in the session container.

  - `BetaManagedAgentsAnthropicSkillParams object`

    An Anthropic-managed skill.

    - `type: "anthropic"`

    - `skill_id: string`

      Identifier of the Anthropic skill (e.g., "xlsx").

      minLength: 1, maxLength: 64

    - `version: optional string or null`

      Version to pin. Defaults to latest if omitted.

      minLength: 1, maxLength: 64

  - `BetaManagedAgentsCustomSkillParams object`

    A user-created custom skill.

    - `type: "custom"`

    - `skill_id: string`

      Tagged ID of the custom skill (e.g., "skill_01XJ5...").

      minLength: 1, maxLength: 64

    - `version: optional string or null`

      Version to pin. Defaults to latest if omitted.

      minLength: 1, maxLength: 64

### Beta Managed Agents URL MCP Server Params

- `BetaManagedAgentsURLMCPServerParams object`

  URL-based MCP server connection.

  - `type: "url"`

  - `name: string`

    Unique name for this server, referenced by mcp_toolset configurations. 1-255 characters.

    minLength: 1, maxLength: 255

  - `url: string`

    Endpoint URL for the MCP server.

    maxLength: 2048

### Beta Managed Agents User Location

- `BetaManagedAgentsUserLocation object`

  Approximate user location for search result localization.

  - `type: "approximate"`

    Location precision. Only "approximate" is supported.

  - `city: optional string or null`

    City name.

    minLength: 1, maxLength: 255

  - `country: optional string or null`

    Two-letter ISO 3166-1 country code, uppercase.

    pattern: ^[A-Z]{2}$

  - `region: optional string or null`

    Region or state name.

    minLength: 1, maxLength: 255

  - `timezone: optional string or null`

    IANA timezone identifier, e.g. "America/Los_Angeles".

    minLength: 1, maxLength: 255

### Beta Managed Agents Web Fetch Tool Config

- `BetaManagedAgentsWebFetchToolConfig object`

  Configuration for the web_fetch tool.

  - `type: "web_fetch"`

  - `enabled: boolean`

  - `name: "web_fetch"`

  - `permission_policy: BetaManagedAgentsAlwaysAllowPolicy or BetaManagedAgentsAlwaysAskPolicy or BetaManagedAgentsAutoPolicy`

    Permission policy for tool execution.

    - `BetaManagedAgentsAlwaysAllowPolicy object`

      Tool calls are automatically approved without user confirmation.

      - `type: "always_allow"`

    - `BetaManagedAgentsAlwaysAskPolicy object`

      Tool calls require user confirmation before execution.

      - `type: "always_ask"`

    - `BetaManagedAgentsAutoPolicy object`

      The server decides each tool call individually: it judges, from the tool, its input, and the session content so far, whether the call is safe to execute or high-risk, and evaluates it to allow when judged safe and to deny when judged high-risk. A call the server cannot reach a judgement on evaluates to ask, or for some causes to deny, for example when the organization is out of credits or has reached a spend limit.

      - `type: "auto"`

  - `url_sources: BetaManagedAgentsWebFetchURLSources or null`

    Which sources contribute URLs the tool may fetch, always in the object form. Null when not set, which allows every source.

    - `client_tool_results: BetaManagedAgentsWebFetchURLSourceToolFilter or null`

      Which custom tools' results contribute URLs that may be fetched. Null when not set, which allows every custom tool's results.

      - `BetaManagedAgentsWebFetchURLSourceAll object`

        Every URL from this source may be fetched. This is the default.

        - `type: "all"`

      - `BetaManagedAgentsWebFetchURLSourceNone object`

        This source contributes no URLs that may be fetched.

        - `type: "none"`

      - `BetaManagedAgentsWebFetchURLSourceOnly object`

        Only the named tools' results contribute URLs that may be fetched.

        - `type: "only"`

        - `tools: array of BetaManagedAgentsWebFetchURLSourceToolReference`

          The tools whose results contribute. Between 1 and 128 entries, each with a different name. An empty list is rejected; use "none" to allow no tool's results.

          - `type: "tool_reference"`

            Must be "tool_reference".

          - `name: string`

            Name of the tool. Compared exactly, so upper and lower case letters are different.

            minLength: 1, maxLength: 128

      - `BetaManagedAgentsWebFetchURLSourceExcept object`

        Every tool's results contribute URLs that may be fetched, except the named tools' results.

        - `type: "except"`

        - `tools: array of BetaManagedAgentsWebFetchURLSourceToolReference`

          The tools whose results do not contribute. Between 1 and 128 entries, each with a different name. An empty list is rejected; use "all" to leave out no tool's results.

          - `type: "tool_reference"`

            Must be "tool_reference".

          - `name: string`

            Name of the tool. Compared exactly, so upper and lower case letters are different.

            minLength: 1, maxLength: 128

    - `server_tool_results: BetaManagedAgentsWebFetchURLSourceToolFilter or null`

      Which of the web_search and web_fetch tools' results contribute URLs that may be fetched. Null when not set, which allows both.

    - `user_input: BetaManagedAgentsWebFetchURLSourceUserInput or null`

      Whether URLs in the text of user messages may be fetched. Null when not set, which allows them.

      - `BetaManagedAgentsWebFetchURLSourceAll object`

        Every URL from this source may be fetched. This is the default.

      - `BetaManagedAgentsWebFetchURLSourceNone object`

        This source contributes no URLs that may be fetched.

  - `allowed_domains: optional array of string`

  - `blocked_domains: optional array of string`

  - `max_content_tokens: optional number or null`

    format: int32

### Beta Managed Agents Web Fetch Tool Config Params

- `BetaManagedAgentsWebFetchToolConfigParams object`

  Configuration override for the web_fetch tool.

  - `type: optional "web_fetch"`

  - `name: "web_fetch"`

    Must be "web_fetch".

  - `allowed_domains: optional array of string`

    Only fetch URLs whose host is one of these domains or a subdomain of one. Each entry is a plain hostname like "docs.example.com" (no scheme, port, or path). At most 64 entries; an empty list is rejected (omit the field instead). Cannot be combined with blocked_domains.

  - `blocked_domains: optional array of string`

    Never fetch URLs whose host is one of these domains or a subdomain of one. Each entry is a plain hostname like "ads.example.com" (no scheme, port, or path). At most 64 entries; an empty list is rejected (omit the field instead). Cannot be combined with allowed_domains.

  - `enabled: optional boolean or null`

    Whether this tool is enabled and available to Claude. Overrides the default_config setting.

  - `max_content_tokens: optional number or null`

    Maximum number of tokens of fetched text content to include in context per call. Does not apply to binary content such as PDFs.

    format: int32

  - `permission_policy: optional BetaManagedAgentsAlwaysAllowPolicy or BetaManagedAgentsAlwaysAskPolicy or BetaManagedAgentsAutoPolicy or null`

    Permission policy for this tool. Controls whether tool calls are auto-approved or require confirmation.

    - `BetaManagedAgentsAlwaysAllowPolicy object`

      Tool calls are automatically approved without user confirmation.

      - `type: "always_allow"`

    - `BetaManagedAgentsAlwaysAskPolicy object`

      Tool calls require user confirmation before execution.

      - `type: "always_ask"`

    - `BetaManagedAgentsAutoPolicy object`

      The server decides each tool call individually: it judges, from the tool, its input, and the session content so far, whether the call is safe to execute or high-risk, and evaluates it to allow when judged safe and to deny when judged high-risk. A call the server cannot reach a judgement on evaluates to ask, or for some causes to deny, for example when the organization is out of credits or has reached a spend limit.

      - `type: "auto"`

  - `url_sources: optional BetaManagedAgentsWebFetchURLSourcesParams or null`

    Which sources contribute URLs the tool may fetch. Omit to allow every source.

    - `client_tool_results: optional BetaManagedAgentsWebFetchURLSourceToolFilterParams or null`

      Which custom tools' results contribute URLs that may be fetched: "all" (the default), "none", or an only or except list. Each name in a list must be a custom tool in the same tools array.

      - `BetaManagedAgentsWebFetchURLSourceShorthand = "all" or "none"`

        String form of a url_sources value that has no field other than its type: "all" means {"type": "all"} and "none" means {"type": "none"}.

        - `"all"`

        - `"none"`

      - `BetaManagedAgentsWebFetchURLSourceToolFilter = BetaManagedAgentsWebFetchURLSourceAll or BetaManagedAgentsWebFetchURLSourceNone or BetaManagedAgentsWebFetchURLSourceOnly or BetaManagedAgentsWebFetchURLSourceExcept`

        Which tools' results contribute URLs that may be fetched.

        - `BetaManagedAgentsWebFetchURLSourceAll object`

          Every URL from this source may be fetched. This is the default.

          - `type: "all"`

        - `BetaManagedAgentsWebFetchURLSourceNone object`

          This source contributes no URLs that may be fetched.

          - `type: "none"`

        - `BetaManagedAgentsWebFetchURLSourceOnly object`

          Only the named tools' results contribute URLs that may be fetched.

          - `type: "only"`

          - `tools: array of BetaManagedAgentsWebFetchURLSourceToolReference`

            The tools whose results contribute. Between 1 and 128 entries, each with a different name. An empty list is rejected; use "none" to allow no tool's results.

            - `type: "tool_reference"`

              Must be "tool_reference".

            - `name: string`

              Name of the tool. Compared exactly, so upper and lower case letters are different.

              minLength: 1, maxLength: 128

        - `BetaManagedAgentsWebFetchURLSourceExcept object`

          Every tool's results contribute URLs that may be fetched, except the named tools' results.

          - `type: "except"`

          - `tools: array of BetaManagedAgentsWebFetchURLSourceToolReference`

            The tools whose results do not contribute. Between 1 and 128 entries, each with a different name. An empty list is rejected; use "all" to leave out no tool's results.

            - `type: "tool_reference"`

              Must be "tool_reference".

            - `name: string`

              Name of the tool. Compared exactly, so upper and lower case letters are different.

              minLength: 1, maxLength: 128

    - `server_tool_results: optional BetaManagedAgentsWebFetchURLSourceToolFilterParams or null`

      Which of the web_search and web_fetch tools' results contribute URLs that may be fetched: "all" (the default), "none", or an only or except list. Each name in a list must be "web_search" or "web_fetch".

    - `user_input: optional BetaManagedAgentsWebFetchURLSourceUserInputParams or null`

      Whether URLs in the text of user messages may be fetched: "all" (the default) or "none".

      - `BetaManagedAgentsWebFetchURLSourceShorthand = "all" or "none"`

        String form of a url_sources value that has no field other than its type: "all" means {"type": "all"} and "none" means {"type": "none"}.

      - `BetaManagedAgentsWebFetchURLSourceUserInput = BetaManagedAgentsWebFetchURLSourceAll or BetaManagedAgentsWebFetchURLSourceNone`

        Whether URLs in the text of user messages may be fetched.

        - `BetaManagedAgentsWebFetchURLSourceAll object`

          Every URL from this source may be fetched. This is the default.

        - `BetaManagedAgentsWebFetchURLSourceNone object`

          This source contributes no URLs that may be fetched.

### Beta Managed Agents Web Fetch URL Source All

- `BetaManagedAgentsWebFetchURLSourceAll object`

  Every URL from this source may be fetched. This is the default.

  - `type: "all"`

### Beta Managed Agents Web Fetch URL Source Except

- `BetaManagedAgentsWebFetchURLSourceExcept object`

  Every tool's results contribute URLs that may be fetched, except the named tools' results.

  - `type: "except"`

  - `tools: array of BetaManagedAgentsWebFetchURLSourceToolReference`

    The tools whose results do not contribute. Between 1 and 128 entries, each with a different name. An empty list is rejected; use "all" to leave out no tool's results.

    - `type: "tool_reference"`

      Must be "tool_reference".

    - `name: string`

      Name of the tool. Compared exactly, so upper and lower case letters are different.

      minLength: 1, maxLength: 128

### Beta Managed Agents Web Fetch URL Source None

- `BetaManagedAgentsWebFetchURLSourceNone object`

  This source contributes no URLs that may be fetched.

  - `type: "none"`

### Beta Managed Agents Web Fetch URL Source Only

- `BetaManagedAgentsWebFetchURLSourceOnly object`

  Only the named tools' results contribute URLs that may be fetched.

  - `type: "only"`

  - `tools: array of BetaManagedAgentsWebFetchURLSourceToolReference`

    The tools whose results contribute. Between 1 and 128 entries, each with a different name. An empty list is rejected; use "none" to allow no tool's results.

    - `type: "tool_reference"`

      Must be "tool_reference".

    - `name: string`

      Name of the tool. Compared exactly, so upper and lower case letters are different.

      minLength: 1, maxLength: 128

### Beta Managed Agents Web Fetch URL Source Shorthand

- `BetaManagedAgentsWebFetchURLSourceShorthand = "all" or "none"`

  String form of a url_sources value that has no field other than its type: "all" means {"type": "all"} and "none" means {"type": "none"}.

  - `"all"`

  - `"none"`

### Beta Managed Agents Web Fetch URL Source Tool Filter

- `BetaManagedAgentsWebFetchURLSourceToolFilter = BetaManagedAgentsWebFetchURLSourceAll or BetaManagedAgentsWebFetchURLSourceNone or BetaManagedAgentsWebFetchURLSourceOnly or BetaManagedAgentsWebFetchURLSourceExcept`

  Which tools' results contribute URLs that may be fetched.

  - `BetaManagedAgentsWebFetchURLSourceAll object`

    Every URL from this source may be fetched. This is the default.

    - `type: "all"`

  - `BetaManagedAgentsWebFetchURLSourceNone object`

    This source contributes no URLs that may be fetched.

    - `type: "none"`

  - `BetaManagedAgentsWebFetchURLSourceOnly object`

    Only the named tools' results contribute URLs that may be fetched.

    - `type: "only"`

    - `tools: array of BetaManagedAgentsWebFetchURLSourceToolReference`

      The tools whose results contribute. Between 1 and 128 entries, each with a different name. An empty list is rejected; use "none" to allow no tool's results.

      - `type: "tool_reference"`

        Must be "tool_reference".

      - `name: string`

        Name of the tool. Compared exactly, so upper and lower case letters are different.

        minLength: 1, maxLength: 128

  - `BetaManagedAgentsWebFetchURLSourceExcept object`

    Every tool's results contribute URLs that may be fetched, except the named tools' results.

    - `type: "except"`

    - `tools: array of BetaManagedAgentsWebFetchURLSourceToolReference`

      The tools whose results do not contribute. Between 1 and 128 entries, each with a different name. An empty list is rejected; use "all" to leave out no tool's results.

      - `type: "tool_reference"`

        Must be "tool_reference".

      - `name: string`

        Name of the tool. Compared exactly, so upper and lower case letters are different.

        minLength: 1, maxLength: 128

### Beta Managed Agents Web Fetch URL Source Tool Filter Params

- `BetaManagedAgentsWebFetchURLSourceToolFilterParams = BetaManagedAgentsWebFetchURLSourceShorthand or BetaManagedAgentsWebFetchURLSourceToolFilter`

  Which tools' results contribute URLs that may be fetched. Accepts the string "all" or "none", or an object whose type is "all", "none", "only" or "except". Responses use the object form.

  - `BetaManagedAgentsWebFetchURLSourceShorthand = "all" or "none"`

    String form of a url_sources value that has no field other than its type: "all" means {"type": "all"} and "none" means {"type": "none"}.

    - `"all"`

    - `"none"`

  - `BetaManagedAgentsWebFetchURLSourceToolFilter = BetaManagedAgentsWebFetchURLSourceAll or BetaManagedAgentsWebFetchURLSourceNone or BetaManagedAgentsWebFetchURLSourceOnly or BetaManagedAgentsWebFetchURLSourceExcept`

    Which tools' results contribute URLs that may be fetched.

    - `BetaManagedAgentsWebFetchURLSourceAll object`

      Every URL from this source may be fetched. This is the default.

      - `type: "all"`

    - `BetaManagedAgentsWebFetchURLSourceNone object`

      This source contributes no URLs that may be fetched.

      - `type: "none"`

    - `BetaManagedAgentsWebFetchURLSourceOnly object`

      Only the named tools' results contribute URLs that may be fetched.

      - `type: "only"`

      - `tools: array of BetaManagedAgentsWebFetchURLSourceToolReference`

        The tools whose results contribute. Between 1 and 128 entries, each with a different name. An empty list is rejected; use "none" to allow no tool's results.

        - `type: "tool_reference"`

          Must be "tool_reference".

        - `name: string`

          Name of the tool. Compared exactly, so upper and lower case letters are different.

          minLength: 1, maxLength: 128

    - `BetaManagedAgentsWebFetchURLSourceExcept object`

      Every tool's results contribute URLs that may be fetched, except the named tools' results.

      - `type: "except"`

      - `tools: array of BetaManagedAgentsWebFetchURLSourceToolReference`

        The tools whose results do not contribute. Between 1 and 128 entries, each with a different name. An empty list is rejected; use "all" to leave out no tool's results.

        - `type: "tool_reference"`

          Must be "tool_reference".

        - `name: string`

          Name of the tool. Compared exactly, so upper and lower case letters are different.

          minLength: 1, maxLength: 128

### Beta Managed Agents Web Fetch URL Source Tool Reference

- `BetaManagedAgentsWebFetchURLSourceToolReference object`

  Names one tool in an only or except list.

  - `type: "tool_reference"`

    Must be "tool_reference".

  - `name: string`

    Name of the tool. Compared exactly, so upper and lower case letters are different.

    minLength: 1, maxLength: 128

### Beta Managed Agents Web Fetch URL Source User Input

- `BetaManagedAgentsWebFetchURLSourceUserInput = BetaManagedAgentsWebFetchURLSourceAll or BetaManagedAgentsWebFetchURLSourceNone`

  Whether URLs in the text of user messages may be fetched.

  - `BetaManagedAgentsWebFetchURLSourceAll object`

    Every URL from this source may be fetched. This is the default.

    - `type: "all"`

  - `BetaManagedAgentsWebFetchURLSourceNone object`

    This source contributes no URLs that may be fetched.

    - `type: "none"`

### Beta Managed Agents Web Fetch URL Source User Input Params

- `BetaManagedAgentsWebFetchURLSourceUserInputParams = BetaManagedAgentsWebFetchURLSourceShorthand or BetaManagedAgentsWebFetchURLSourceUserInput`

  Whether URLs in the text of user messages may be fetched. Accepts the string "all" or "none", or the object {"type": "all"} or {"type": "none"}. Responses use the object form.

  - `BetaManagedAgentsWebFetchURLSourceShorthand = "all" or "none"`

    String form of a url_sources value that has no field other than its type: "all" means {"type": "all"} and "none" means {"type": "none"}.

    - `"all"`

    - `"none"`

  - `BetaManagedAgentsWebFetchURLSourceUserInput = BetaManagedAgentsWebFetchURLSourceAll or BetaManagedAgentsWebFetchURLSourceNone`

    Whether URLs in the text of user messages may be fetched.

    - `BetaManagedAgentsWebFetchURLSourceAll object`

      Every URL from this source may be fetched. This is the default.

      - `type: "all"`

    - `BetaManagedAgentsWebFetchURLSourceNone object`

      This source contributes no URLs that may be fetched.

      - `type: "none"`

### Beta Managed Agents Web Fetch URL Sources

- `BetaManagedAgentsWebFetchURLSources object`

  Which sources contribute URLs the web_fetch tool may fetch. A key that is null was not set and allows every URL from that source.

  - `client_tool_results: BetaManagedAgentsWebFetchURLSourceToolFilter or null`

    Which custom tools' results contribute URLs that may be fetched. Null when not set, which allows every custom tool's results.

    - `BetaManagedAgentsWebFetchURLSourceAll object`

      Every URL from this source may be fetched. This is the default.

      - `type: "all"`

    - `BetaManagedAgentsWebFetchURLSourceNone object`

      This source contributes no URLs that may be fetched.

      - `type: "none"`

    - `BetaManagedAgentsWebFetchURLSourceOnly object`

      Only the named tools' results contribute URLs that may be fetched.

      - `type: "only"`

      - `tools: array of BetaManagedAgentsWebFetchURLSourceToolReference`

        The tools whose results contribute. Between 1 and 128 entries, each with a different name. An empty list is rejected; use "none" to allow no tool's results.

        - `type: "tool_reference"`

          Must be "tool_reference".

        - `name: string`

          Name of the tool. Compared exactly, so upper and lower case letters are different.

          minLength: 1, maxLength: 128

    - `BetaManagedAgentsWebFetchURLSourceExcept object`

      Every tool's results contribute URLs that may be fetched, except the named tools' results.

      - `type: "except"`

      - `tools: array of BetaManagedAgentsWebFetchURLSourceToolReference`

        The tools whose results do not contribute. Between 1 and 128 entries, each with a different name. An empty list is rejected; use "all" to leave out no tool's results.

        - `type: "tool_reference"`

          Must be "tool_reference".

        - `name: string`

          Name of the tool. Compared exactly, so upper and lower case letters are different.

          minLength: 1, maxLength: 128

  - `server_tool_results: BetaManagedAgentsWebFetchURLSourceToolFilter or null`

    Which of the web_search and web_fetch tools' results contribute URLs that may be fetched. Null when not set, which allows both.

  - `user_input: BetaManagedAgentsWebFetchURLSourceUserInput or null`

    Whether URLs in the text of user messages may be fetched. Null when not set, which allows them.

    - `BetaManagedAgentsWebFetchURLSourceAll object`

      Every URL from this source may be fetched. This is the default.

    - `BetaManagedAgentsWebFetchURLSourceNone object`

      This source contributes no URLs that may be fetched.

### Beta Managed Agents Web Fetch URL Sources Params

- `BetaManagedAgentsWebFetchURLSourcesParams object`

  Which sources contribute URLs the web_fetch tool may fetch. When web_fetch is limited to URLs the conversation has already shown the model (in a user message, a custom tool's result, or an earlier web_search or web_fetch result), each key narrows one of those sources and defaults to "all". Setting all three keys to "none" is rejected.

  - `client_tool_results: optional BetaManagedAgentsWebFetchURLSourceToolFilterParams or null`

    Which custom tools' results contribute URLs that may be fetched: "all" (the default), "none", or an only or except list. Each name in a list must be a custom tool in the same tools array.

    - `BetaManagedAgentsWebFetchURLSourceShorthand = "all" or "none"`

      String form of a url_sources value that has no field other than its type: "all" means {"type": "all"} and "none" means {"type": "none"}.

      - `"all"`

      - `"none"`

    - `BetaManagedAgentsWebFetchURLSourceToolFilter = BetaManagedAgentsWebFetchURLSourceAll or BetaManagedAgentsWebFetchURLSourceNone or BetaManagedAgentsWebFetchURLSourceOnly or BetaManagedAgentsWebFetchURLSourceExcept`

      Which tools' results contribute URLs that may be fetched.

      - `BetaManagedAgentsWebFetchURLSourceAll object`

        Every URL from this source may be fetched. This is the default.

        - `type: "all"`

      - `BetaManagedAgentsWebFetchURLSourceNone object`

        This source contributes no URLs that may be fetched.

        - `type: "none"`

      - `BetaManagedAgentsWebFetchURLSourceOnly object`

        Only the named tools' results contribute URLs that may be fetched.

        - `type: "only"`

        - `tools: array of BetaManagedAgentsWebFetchURLSourceToolReference`

          The tools whose results contribute. Between 1 and 128 entries, each with a different name. An empty list is rejected; use "none" to allow no tool's results.

          - `type: "tool_reference"`

            Must be "tool_reference".

          - `name: string`

            Name of the tool. Compared exactly, so upper and lower case letters are different.

            minLength: 1, maxLength: 128

      - `BetaManagedAgentsWebFetchURLSourceExcept object`

        Every tool's results contribute URLs that may be fetched, except the named tools' results.

        - `type: "except"`

        - `tools: array of BetaManagedAgentsWebFetchURLSourceToolReference`

          The tools whose results do not contribute. Between 1 and 128 entries, each with a different name. An empty list is rejected; use "all" to leave out no tool's results.

          - `type: "tool_reference"`

            Must be "tool_reference".

          - `name: string`

            Name of the tool. Compared exactly, so upper and lower case letters are different.

            minLength: 1, maxLength: 128

  - `server_tool_results: optional BetaManagedAgentsWebFetchURLSourceToolFilterParams or null`

    Which of the web_search and web_fetch tools' results contribute URLs that may be fetched: "all" (the default), "none", or an only or except list. Each name in a list must be "web_search" or "web_fetch".

  - `user_input: optional BetaManagedAgentsWebFetchURLSourceUserInputParams or null`

    Whether URLs in the text of user messages may be fetched: "all" (the default) or "none".

    - `BetaManagedAgentsWebFetchURLSourceShorthand = "all" or "none"`

      String form of a url_sources value that has no field other than its type: "all" means {"type": "all"} and "none" means {"type": "none"}.

    - `BetaManagedAgentsWebFetchURLSourceUserInput = BetaManagedAgentsWebFetchURLSourceAll or BetaManagedAgentsWebFetchURLSourceNone`

      Whether URLs in the text of user messages may be fetched.

      - `BetaManagedAgentsWebFetchURLSourceAll object`

        Every URL from this source may be fetched. This is the default.

      - `BetaManagedAgentsWebFetchURLSourceNone object`

        This source contributes no URLs that may be fetched.

### Beta Managed Agents Web Search Tool Config

- `BetaManagedAgentsWebSearchToolConfig object`

  Configuration for the web_search tool.

  - `type: "web_search"`

  - `enabled: boolean`

  - `name: "web_search"`

  - `permission_policy: BetaManagedAgentsAlwaysAllowPolicy or BetaManagedAgentsAlwaysAskPolicy or BetaManagedAgentsAutoPolicy`

    Permission policy for tool execution.

    - `BetaManagedAgentsAlwaysAllowPolicy object`

      Tool calls are automatically approved without user confirmation.

      - `type: "always_allow"`

    - `BetaManagedAgentsAlwaysAskPolicy object`

      Tool calls require user confirmation before execution.

      - `type: "always_ask"`

    - `BetaManagedAgentsAutoPolicy object`

      The server decides each tool call individually: it judges, from the tool, its input, and the session content so far, whether the call is safe to execute or high-risk, and evaluates it to allow when judged safe and to deny when judged high-risk. A call the server cannot reach a judgement on evaluates to ask, or for some causes to deny, for example when the organization is out of credits or has reached a spend limit.

      - `type: "auto"`

  - `allowed_domains: optional array of string`

  - `blocked_domains: optional array of string`

  - `user_location: optional BetaManagedAgentsUserLocation or null`

    Approximate user location for search result localization.

    - `type: "approximate"`

      Location precision. Only "approximate" is supported.

    - `city: optional string or null`

      City name.

      minLength: 1, maxLength: 255

    - `country: optional string or null`

      Two-letter ISO 3166-1 country code, uppercase.

      pattern: ^[A-Z]{2}$

    - `region: optional string or null`

      Region or state name.

      minLength: 1, maxLength: 255

    - `timezone: optional string or null`

      IANA timezone identifier, e.g. "America/Los_Angeles".

      minLength: 1, maxLength: 255

### Beta Managed Agents Web Search Tool Config Params

- `BetaManagedAgentsWebSearchToolConfigParams object`

  Configuration override for the web_search tool.

  - `type: optional "web_search"`

  - `name: "web_search"`

    Must be "web_search".

  - `allowed_domains: optional array of string`

    Only return search results whose host is one of these domains or a subdomain of one. Each entry is a plain hostname like "docs.example.com" (no scheme or port; an optional path suffix is accepted). At most 64 entries; an empty list is rejected (omit the field instead). Cannot be combined with blocked_domains.

  - `blocked_domains: optional array of string`

    Never return search results whose host is one of these domains or a subdomain of one. Each entry is a plain hostname like "ads.example.com" (no scheme or port; an optional path suffix is accepted). At most 64 entries; an empty list is rejected (omit the field instead). Cannot be combined with allowed_domains.

  - `enabled: optional boolean or null`

    Whether this tool is enabled and available to Claude. Overrides the default_config setting.

  - `permission_policy: optional BetaManagedAgentsAlwaysAllowPolicy or BetaManagedAgentsAlwaysAskPolicy or BetaManagedAgentsAutoPolicy or null`

    Permission policy for this tool. Controls whether tool calls are auto-approved or require confirmation.

    - `BetaManagedAgentsAlwaysAllowPolicy object`

      Tool calls are automatically approved without user confirmation.

      - `type: "always_allow"`

    - `BetaManagedAgentsAlwaysAskPolicy object`

      Tool calls require user confirmation before execution.

      - `type: "always_ask"`

    - `BetaManagedAgentsAutoPolicy object`

      The server decides each tool call individually: it judges, from the tool, its input, and the session content so far, whether the call is safe to execute or high-risk, and evaluates it to allow when judged safe and to deny when judged high-risk. A call the server cannot reach a judgement on evaluates to ask, or for some causes to deny, for example when the organization is out of credits or has reached a spend limit.

      - `type: "auto"`

  - `user_location: optional BetaManagedAgentsUserLocation or null`

    Approximate user location for search result localization.

    - `type: "approximate"`

      Location precision. Only "approximate" is supported.

    - `city: optional string or null`

      City name.

      minLength: 1, maxLength: 255

    - `country: optional string or null`

      Two-letter ISO 3166-1 country code, uppercase.

      pattern: ^[A-Z]{2}$

    - `region: optional string or null`

      Region or state name.

      minLength: 1, maxLength: 255

    - `timezone: optional string or null`

      IANA timezone identifier, e.g. "America/Los_Angeles".

      minLength: 1, maxLength: 255

### Beta Managed Agents Write Tool Config

- `BetaManagedAgentsWriteToolConfig object`

  Configuration for the write tool.

  - `type: "write"`

  - `enabled: boolean`

  - `name: "write"`

  - `permission_policy: BetaManagedAgentsAlwaysAllowPolicy or BetaManagedAgentsAlwaysAskPolicy or BetaManagedAgentsAutoPolicy`

    Permission policy for tool execution.

    - `BetaManagedAgentsAlwaysAllowPolicy object`

      Tool calls are automatically approved without user confirmation.

      - `type: "always_allow"`

    - `BetaManagedAgentsAlwaysAskPolicy object`

      Tool calls require user confirmation before execution.

      - `type: "always_ask"`

    - `BetaManagedAgentsAutoPolicy object`

      The server decides each tool call individually: it judges, from the tool, its input, and the session content so far, whether the call is safe to execute or high-risk, and evaluates it to allow when judged safe and to deny when judged high-risk. A call the server cannot reach a judgement on evaluates to ask, or for some causes to deny, for example when the organization is out of credits or has reached a spend limit.

      - `type: "auto"`

### Beta Managed Agents Write Tool Config Params

- `BetaManagedAgentsWriteToolConfigParams object`

  Configuration override for the write tool.

  - `type: optional "write"`

  - `name: "write"`

    Must be "write".

  - `enabled: optional boolean or null`

    Whether this tool is enabled and available to Claude. Overrides the default_config setting.

  - `permission_policy: optional BetaManagedAgentsAlwaysAllowPolicy or BetaManagedAgentsAlwaysAskPolicy or BetaManagedAgentsAutoPolicy or null`

    Permission policy for this tool. Controls whether tool calls are auto-approved or require confirmation.

    - `BetaManagedAgentsAlwaysAllowPolicy object`

      Tool calls are automatically approved without user confirmation.

      - `type: "always_allow"`

    - `BetaManagedAgentsAlwaysAskPolicy object`

      Tool calls require user confirmation before execution.

      - `type: "always_ask"`

    - `BetaManagedAgentsAutoPolicy object`

      The server decides each tool call individually: it judges, from the tool, its input, and the session content so far, whether the call is safe to execute or high-risk, and evaluates it to allow when judged safe and to deny when judged high-risk. A call the server cannot reach a judgement on evaluates to ask, or for some causes to deny, for example when the organization is out of credits or has reached a spend limit.

      - `type: "auto"`

## Agents › Versions

### List Agent Versions

**GET** `/v1/agents/{agent_id}/versions`

List Agent Versions

#### Path parameters

- `agent_id: string`

  Agent ID to list versions for.

#### Query parameters

- `limit: optional number`

  Maximum results per page. Default 20, maximum 100.

  format: int32, maximum: 100

- `page: optional string`

  Opaque pagination cursor.

#### Headers

- `"anthropic-version": optional string`

  The version of the Claude API you want to use.

  Read more about versioning and our version history [here](https://platform.claude.com/docs/en/api/versioning?sdk=http).

- `"anthropic-beta": optional array of AnthropicBeta`

  This endpoint is in beta: requests must send `managed-agents-2026-04-01` in this header.

  - `string`

  - `"computer-use-2024-10-22"`

  - `"computer-use-2025-01-24"`

  - `"output-128k-2025-02-19"`

  - `"mcp-client-2025-04-04"`

  - `"mcp-client-2025-11-20"`

  - `"dev-full-thinking-2025-05-14"`

  - `"interleaved-thinking-2025-05-14"`

  - `"code-execution-2025-05-22"`

  - `"context-1m-2025-08-07"`

  - `"context-management-2025-06-27"`

  - `"model-context-window-exceeded-2025-08-26"`

  - `"fast-mode-2026-02-01"`

  - `"output-300k-2026-03-24"`

  - `"user-profiles-2026-03-24"`

  - `"user-profiles-2026-08-18"`

  - `"user-profiles-2026-09-04"`

  - `"advisor-tool-2026-03-01"`

  - `"managed-agents-2026-04-01"`

  - `"dreaming-2026-04-21"`

  - `"thinking-token-count-2026-05-13"`

  - `"server-side-fallback-2026-06-01"`

  - `"server-side-fallback-2026-07-01"`

  - `"fallback-credit-2026-06-01"`

  - `"fallback-credit-2026-07-01"`

  - `"agent-memory-2026-07-22"`

  - `"mid-conversation-tool-changes-2026-07-01"`

  - `"compact-2026-01-12"`

  - `"computer-use-2025-11-24"`

  - `"mcp-tunnels-2026-06-22"`

  - `"structured-outputs-2025-11-13"`

  - `"task-budgets-2026-03-13"`

  - `"thinking-display-updates-2026-08-18"`

  - `"mid-conversation-output-config-2026-07-01"`

  - `"thinking-binding-controls-2026-08-01"`

  - `"mid-conversation-system-clear-at-2026-08-21"`

  - `"compact-2026-09-04"`

  - `"inline-tools-2026-09-15"`

  - `"mcp-client-2026-09-15"`

  - `"ce-plugins-2026-09-01"`

  - `"spend-limit-reads-2026-09-26"`

  - `"telemetry-destinations-2026-08-11"`

  - `"webhooks-2026-10-07"`

  - `"admin-user-sign-out-2026-10-08"`

  - `"message-threads-2026-08-12"`

  - `"analytics-usage-cost-2026-08-24"`

  - `"experimental-claude-tag-2026-10-21"`

  - `"admin-ip-allowlist-2026-10-22"`

  - `"ce-claude-code-managed-settings-2026-10-06"`

  - `"ce-connectors-2026-09-16"`

  - `"ce-project-tags-2026-10-09"`

  - `"efs-2026-10-01"`

  - `"google-managed-data-controls-2026-09-01"`

  - `"mcp-client-2026-11-21"`

  - `"platform-efs-attestation-2026-11-05"`

  - `"resumption-2026-10-08"`

  - `"thinking-display-titles-2026-12-01"`

  - `"user-profiles-billing-2026-10-01"`

- `"anthropic-workspace-id": optional string`

  Optional header to select the Workspace for this request. The value is a Workspace ID (for example, `wrkspc_011CZkZaBF1tNoB5wlCeusgy`).

  Only needed for credentials that can act on more than one Workspace. A credential that belongs to a specific Workspace may omit it; if sent, it must match that Workspace.

#### Returns

- `data: array of BetaManagedAgentsAgent`

  Agent versions.

  - `type: "agent"`

  - `id: string`

  - `archived_at: string or null`

    When the agent was archived. Null if not archived.

    format: date-time

  - `created_at: string`

    A timestamp in RFC 3339 format

    format: date-time

  - `description: string or null`

  - `execution_identity: BetaManagedAgentsExecutionIdentity`

    Execution principal for runs of this agent. Always present; `{"type": "service_account"}` when runs carry no customer-named principal.

    - `BetaManagedAgentsAWSRoleExecutionIdentity object`

      An AWS IAM role principal as returned in API responses.

      - `type: "aws_role"`

      - `role_arn: string`

        The IAM role's ARN.

    - `BetaManagedAgentsServiceAccountExecutionIdentity object`

      The Anthropic-managed service account as returned in API responses.

      - `type: "service_account"`

  - `mcp_servers: array of BetaManagedAgentsMCPServerURLDefinition`

    - `type: "url"`

    - `name: string`

    - `url: string`

  - `metadata: map[string]`

  - `model: BetaManagedAgentsModelConfig`

    Model identifier and configuration.

    - `id: BetaManagedAgentsModel`

      The model that will power your agent.

      See [models](https://docs.anthropic.com/en/docs/models-overview) for additional details and options.

      - `"claude-opus-5-6"`

        Powerful intelligence for coding, knowledge work, and long-running agents

      - `"claude-sonnet-5-6"`

        Efficient model for coding and agents

      - `"claude-fable-5-2"`

        Built for the most ambitious work in coding, enterprise workflows, and the sciences

      - `"claude-haiku-5-5"`

        Fastest model for high-volume, real-time tasks

      - `"claude-sonnet-5-5"`

        Efficient model for coding and agents

      - `"claude-opus-5-5"`

        Powerful intelligence for coding, knowledge work, and long-running agents

      - `"claude-fable-5-1"`

        Frontier intelligence for ambitious tasks across coding, scientific discovery, and enterprise workflows

      - `"claude-sonnet-5"`

        Efficient model for coding and agents

      - `"claude-fable-5"`

        Next generation of intelligence for the hardest knowledge work and coding problems

      - `"claude-opus-5"`

        Powerful intelligence for long-running agents and coding

      - `"claude-opus-4-8"`

        Powerful intelligence for long-running agents and coding

      - `"claude-opus-4-7"`

        Powerful intelligence for long-running agents and coding

      - `"claude-opus-4-6"`

        Powerful intelligence for long-running agents and coding

      - `"claude-sonnet-4-6"`

        Best combination of speed and intelligence

      - `"claude-haiku-4-5"`

      - `"claude-haiku-4-5-20251001"`

      - `"claude-opus-4-5"`

        **Deprecated**: Will reach end-of-life on January 22, 2027. Please migrate to claude-opus-5-5. Visit https://docs.anthropic.com/en/docs/resources/model-deprecations for more information.

        Powerful intelligence for long-running agents and coding

      - `"claude-opus-4-5-20251101"`

        **Deprecated**: Will reach end-of-life on January 22, 2027. Please migrate to claude-opus-5-5. Visit https://docs.anthropic.com/en/docs/resources/model-deprecations for more information.

        Powerful intelligence for long-running agents and coding

      - `string`

    - `effort: optional BetaManagedAgentsEffortLow or BetaManagedAgentsEffortMedium or BetaManagedAgentsEffortHigh or 2 more`

      How hard Claude works on each inference call. One of `low`, `medium`, `high`, `xhigh`, `max`. Always present; resolved to the per-model default at save time when not supplied.

      - `BetaManagedAgentsEffortLow object`

        Low effort. Favors latency over reasoning depth.

        - `type: "low"`

      - `BetaManagedAgentsEffortMedium object`

        Medium effort. Balances latency and reasoning depth.

        - `type: "medium"`

      - `BetaManagedAgentsEffortHigh object`

        High effort. Favors reasoning depth.

        - `type: "high"`

      - `BetaManagedAgentsEffortXHigh object`

        Extra-high effort. Not all models accept this level.

        - `type: "xhigh"`

      - `BetaManagedAgentsEffortMax object`

        Maximum effort. Favors reasoning depth over latency.

        - `type: "max"`

    - `inference_geo: optional string`

      Geographic region for model inference. When unset, requests fall through to the workspace's default_inference_geo.

    - `speed: optional "standard" or "fast"`

      Inference speed mode. `fast` provides significantly faster output token generation at premium pricing. Defaults to `standard`. Not all models support `fast`; invalid combinations are rejected at create time.

      - `"standard"`

      - `"fast"`

  - `multiagent: BetaManagedAgentsMultiagent or null`

    Multiagent orchestration configuration. Null when the agent is single-threaded.

    - `BetaManagedAgentsMultiagentCoordinator object`

      Resolved coordinator topology with a concrete agent roster.

      - `type: "coordinator"`

      - `agents: array of BetaManagedAgentsAgentReference or BetaManagedAgentsAdvisor`

        Agents the coordinator may spawn as session threads, each resolved to a specific version.

        - `BetaManagedAgentsAgentReference object`

          A resolved agent reference with a concrete version.

          - `type: "agent"`

          - `id: string`

          - `version: number`

            format: int32

        - `BetaManagedAgentsAdvisor object`

          Platform advisor roster entry: a model the session's primary thread may consult mid-turn.

          - `type: "advisor"`

          - `model: string`

            The advisor model id.

    - `BetaManagedAgentsMultiagent20261001 object`

      Resolved multiagent configuration with three members, each enabled or disabled on its own.

      - `type: "multiagent_20261001"`

      - `advisor: BetaManagedAgentsMultiagentAdvisor`

        Whether the session's primary thread can consult an advisor model.

        - `BetaManagedAgentsMultiagentAdvisorEnabled object`

          The session's primary thread can consult `model` mid-turn.

          - `type: "enabled"`

          - `model: string`

            The advisor model id.

        - `BetaManagedAgentsMultiagentAdvisorDisabled object`

          The agent has no advisor.

          - `type: "disabled"`

      - `subagents: BetaManagedAgentsMultiagentSubagents`

        Whether the agent can spawn session threads.

        - `BetaManagedAgentsMultiagentSubagentsEnabled object`

          The agent can spawn session threads.

          - `type: "enabled"`

          - `inline_agents: BetaManagedAgentsMultiagentInlineAgents`

            Whether the agent can define inline agents, which are not saved, when it spawns session threads.

            - `BetaManagedAgentsMultiagentInlineAgentsEnabled object`

              The agent can define inline agents.

              - `type: "enabled"`

            - `BetaManagedAgentsMultiagentInlineAgentsDisabled object`

              The agent cannot define inline agents.

              - `type: "disabled"`

          - `predefined_agents: array of BetaManagedAgentsAgentReference`

            Predefined agents, which are saved agents that this agent can spawn as session threads, each resolved to a specific version.

            - `type: "agent"`

            - `id: string`

            - `version: number`

              format: int32

        - `BetaManagedAgentsMultiagentSubagentsDisabled object`

          The agent cannot spawn session threads.

          - `type: "disabled"`

      - `workflows: BetaManagedAgentsMultiagentWorkflows`

        Whether the agent can start workflow runs.

        - `BetaManagedAgentsMultiagentWorkflowsEnabled object`

          The agent can start workflow runs.

          - `type: "enabled"`

          - `inline_agents: BetaManagedAgentsMultiagentInlineAgents`

            Whether a run's plan can define inline agents, which are not saved.

          - `predefined_agents: array of BetaManagedAgentsAgentReference`

            Predefined agents, which are saved agents that a run's plan can use, each resolved to a specific version.

            - `type: "agent"`

            - `id: string`

            - `version: number`

              format: int32

        - `BetaManagedAgentsMultiagentWorkflowsDisabled object`

          The agent cannot start workflow runs.

          - `type: "disabled"`

  - `name: string`

  - `skills: array of BetaManagedAgentsAnthropicSkill or BetaManagedAgentsCustomSkill`

    - `BetaManagedAgentsAnthropicSkill object`

      A resolved Anthropic-managed skill.

      - `type: "anthropic"`

      - `skill_id: string`

      - `version: string`

    - `BetaManagedAgentsCustomSkill object`

      A resolved user-created custom skill.

      - `type: "custom"`

      - `skill_id: string`

      - `version: string`

  - `system: string or null`

  - `tools: array of BetaManagedAgentsAgentToolset20260401 or BetaManagedAgentsMCPToolset or BetaManagedAgentsCustomTool`

    - `BetaManagedAgentsAgentToolset20260401 object`

      - `type: "agent_toolset_20260401"`

      - `configs: array of BetaManagedAgentsAgentToolConfig`

        - `BetaManagedAgentsBashToolConfig object`

          Configuration for the bash tool.

          - `type: "bash"`

          - `enabled: boolean`

          - `name: "bash"`

          - `permission_policy: BetaManagedAgentsAlwaysAllowPolicy or BetaManagedAgentsAlwaysAskPolicy or BetaManagedAgentsAutoPolicy`

            Permission policy for tool execution.

            - `BetaManagedAgentsAlwaysAllowPolicy object`

              Tool calls are automatically approved without user confirmation.

              - `type: "always_allow"`

            - `BetaManagedAgentsAlwaysAskPolicy object`

              Tool calls require user confirmation before execution.

              - `type: "always_ask"`

            - `BetaManagedAgentsAutoPolicy object`

              The server decides each tool call individually: it judges, from the tool, its input, and the session content so far, whether the call is safe to execute or high-risk, and evaluates it to allow when judged safe and to deny when judged high-risk. A call the server cannot reach a judgement on evaluates to ask, or for some causes to deny, for example when the organization is out of credits or has reached a spend limit.

              - `type: "auto"`

        - `BetaManagedAgentsEditToolConfig object`

          Configuration for the edit tool.

          - `type: "edit"`

          - `enabled: boolean`

          - `name: "edit"`

          - `permission_policy: BetaManagedAgentsAlwaysAllowPolicy or BetaManagedAgentsAlwaysAskPolicy or BetaManagedAgentsAutoPolicy`

            Permission policy for tool execution.

            - `BetaManagedAgentsAlwaysAllowPolicy object`

              Tool calls are automatically approved without user confirmation.

            - `BetaManagedAgentsAlwaysAskPolicy object`

              Tool calls require user confirmation before execution.

            - `BetaManagedAgentsAutoPolicy object`

              The server decides each tool call individually: it judges, from the tool, its input, and the session content so far, whether the call is safe to execute or high-risk, and evaluates it to allow when judged safe and to deny when judged high-risk. A call the server cannot reach a judgement on evaluates to ask, or for some causes to deny, for example when the organization is out of credits or has reached a spend limit.

        - `BetaManagedAgentsReadToolConfig object`

          Configuration for the read tool.

          - `type: "read"`

          - `enabled: boolean`

          - `name: "read"`

          - `permission_policy: BetaManagedAgentsAlwaysAllowPolicy or BetaManagedAgentsAlwaysAskPolicy or BetaManagedAgentsAutoPolicy`

            Permission policy for tool execution.

            - `BetaManagedAgentsAlwaysAllowPolicy object`

              Tool calls are automatically approved without user confirmation.

            - `BetaManagedAgentsAlwaysAskPolicy object`

              Tool calls require user confirmation before execution.

            - `BetaManagedAgentsAutoPolicy object`

              The server decides each tool call individually: it judges, from the tool, its input, and the session content so far, whether the call is safe to execute or high-risk, and evaluates it to allow when judged safe and to deny when judged high-risk. A call the server cannot reach a judgement on evaluates to ask, or for some causes to deny, for example when the organization is out of credits or has reached a spend limit.

        - `BetaManagedAgentsWriteToolConfig object`

          Configuration for the write tool.

          - `type: "write"`

          - `enabled: boolean`

          - `name: "write"`

          - `permission_policy: BetaManagedAgentsAlwaysAllowPolicy or BetaManagedAgentsAlwaysAskPolicy or BetaManagedAgentsAutoPolicy`

            Permission policy for tool execution.

            - `BetaManagedAgentsAlwaysAllowPolicy object`

              Tool calls are automatically approved without user confirmation.

            - `BetaManagedAgentsAlwaysAskPolicy object`

              Tool calls require user confirmation before execution.

            - `BetaManagedAgentsAutoPolicy object`

              The server decides each tool call individually: it judges, from the tool, its input, and the session content so far, whether the call is safe to execute or high-risk, and evaluates it to allow when judged safe and to deny when judged high-risk. A call the server cannot reach a judgement on evaluates to ask, or for some causes to deny, for example when the organization is out of credits or has reached a spend limit.

        - `BetaManagedAgentsGlobToolConfig object`

          Configuration for the glob tool.

          - `type: "glob"`

          - `enabled: boolean`

          - `name: "glob"`

          - `permission_policy: BetaManagedAgentsAlwaysAllowPolicy or BetaManagedAgentsAlwaysAskPolicy or BetaManagedAgentsAutoPolicy`

            Permission policy for tool execution.

            - `BetaManagedAgentsAlwaysAllowPolicy object`

              Tool calls are automatically approved without user confirmation.

            - `BetaManagedAgentsAlwaysAskPolicy object`

              Tool calls require user confirmation before execution.

            - `BetaManagedAgentsAutoPolicy object`

              The server decides each tool call individually: it judges, from the tool, its input, and the session content so far, whether the call is safe to execute or high-risk, and evaluates it to allow when judged safe and to deny when judged high-risk. A call the server cannot reach a judgement on evaluates to ask, or for some causes to deny, for example when the organization is out of credits or has reached a spend limit.

        - `BetaManagedAgentsGrepToolConfig object`

          Configuration for the grep tool.

          - `type: "grep"`

          - `enabled: boolean`

          - `name: "grep"`

          - `permission_policy: BetaManagedAgentsAlwaysAllowPolicy or BetaManagedAgentsAlwaysAskPolicy or BetaManagedAgentsAutoPolicy`

            Permission policy for tool execution.

            - `BetaManagedAgentsAlwaysAllowPolicy object`

              Tool calls are automatically approved without user confirmation.

            - `BetaManagedAgentsAlwaysAskPolicy object`

              Tool calls require user confirmation before execution.

            - `BetaManagedAgentsAutoPolicy object`

              The server decides each tool call individually: it judges, from the tool, its input, and the session content so far, whether the call is safe to execute or high-risk, and evaluates it to allow when judged safe and to deny when judged high-risk. A call the server cannot reach a judgement on evaluates to ask, or for some causes to deny, for example when the organization is out of credits or has reached a spend limit.

        - `BetaManagedAgentsWebFetchToolConfig object`

          Configuration for the web_fetch tool.

          - `type: "web_fetch"`

          - `enabled: boolean`

          - `name: "web_fetch"`

          - `permission_policy: BetaManagedAgentsAlwaysAllowPolicy or BetaManagedAgentsAlwaysAskPolicy or BetaManagedAgentsAutoPolicy`

            Permission policy for tool execution.

            - `BetaManagedAgentsAlwaysAllowPolicy object`

              Tool calls are automatically approved without user confirmation.

            - `BetaManagedAgentsAlwaysAskPolicy object`

              Tool calls require user confirmation before execution.

            - `BetaManagedAgentsAutoPolicy object`

              The server decides each tool call individually: it judges, from the tool, its input, and the session content so far, whether the call is safe to execute or high-risk, and evaluates it to allow when judged safe and to deny when judged high-risk. A call the server cannot reach a judgement on evaluates to ask, or for some causes to deny, for example when the organization is out of credits or has reached a spend limit.

          - `url_sources: BetaManagedAgentsWebFetchURLSources or null`

            Which sources contribute URLs the tool may fetch, always in the object form. Null when not set, which allows every source.

            - `client_tool_results: BetaManagedAgentsWebFetchURLSourceToolFilter or null`

              Which custom tools' results contribute URLs that may be fetched. Null when not set, which allows every custom tool's results.

              - `BetaManagedAgentsWebFetchURLSourceAll object`

                Every URL from this source may be fetched. This is the default.

                - `type: "all"`

              - `BetaManagedAgentsWebFetchURLSourceNone object`

                This source contributes no URLs that may be fetched.

                - `type: "none"`

              - `BetaManagedAgentsWebFetchURLSourceOnly object`

                Only the named tools' results contribute URLs that may be fetched.

                - `type: "only"`

                - `tools: array of BetaManagedAgentsWebFetchURLSourceToolReference`

                  The tools whose results contribute. Between 1 and 128 entries, each with a different name. An empty list is rejected; use "none" to allow no tool's results.

                  - `type: "tool_reference"`

                    Must be "tool_reference".

                  - `name: string`

                    Name of the tool. Compared exactly, so upper and lower case letters are different.

                    minLength: 1, maxLength: 128

              - `BetaManagedAgentsWebFetchURLSourceExcept object`

                Every tool's results contribute URLs that may be fetched, except the named tools' results.

                - `type: "except"`

                - `tools: array of BetaManagedAgentsWebFetchURLSourceToolReference`

                  The tools whose results do not contribute. Between 1 and 128 entries, each with a different name. An empty list is rejected; use "all" to leave out no tool's results.

                  - `type: "tool_reference"`

                    Must be "tool_reference".

                  - `name: string`

                    Name of the tool. Compared exactly, so upper and lower case letters are different.

                    minLength: 1, maxLength: 128

            - `server_tool_results: BetaManagedAgentsWebFetchURLSourceToolFilter or null`

              Which of the web_search and web_fetch tools' results contribute URLs that may be fetched. Null when not set, which allows both.

            - `user_input: BetaManagedAgentsWebFetchURLSourceUserInput or null`

              Whether URLs in the text of user messages may be fetched. Null when not set, which allows them.

              - `BetaManagedAgentsWebFetchURLSourceAll object`

                Every URL from this source may be fetched. This is the default.

              - `BetaManagedAgentsWebFetchURLSourceNone object`

                This source contributes no URLs that may be fetched.

          - `allowed_domains: optional array of string`

          - `blocked_domains: optional array of string`

          - `max_content_tokens: optional number or null`

            format: int32

        - `BetaManagedAgentsWebSearchToolConfig object`

          Configuration for the web_search tool.

          - `type: "web_search"`

          - `enabled: boolean`

          - `name: "web_search"`

          - `permission_policy: BetaManagedAgentsAlwaysAllowPolicy or BetaManagedAgentsAlwaysAskPolicy or BetaManagedAgentsAutoPolicy`

            Permission policy for tool execution.

            - `BetaManagedAgentsAlwaysAllowPolicy object`

              Tool calls are automatically approved without user confirmation.

            - `BetaManagedAgentsAlwaysAskPolicy object`

              Tool calls require user confirmation before execution.

            - `BetaManagedAgentsAutoPolicy object`

              The server decides each tool call individually: it judges, from the tool, its input, and the session content so far, whether the call is safe to execute or high-risk, and evaluates it to allow when judged safe and to deny when judged high-risk. A call the server cannot reach a judgement on evaluates to ask, or for some causes to deny, for example when the organization is out of credits or has reached a spend limit.

          - `allowed_domains: optional array of string`

          - `blocked_domains: optional array of string`

          - `user_location: optional BetaManagedAgentsUserLocation or null`

            Approximate user location for search result localization.

            - `type: "approximate"`

              Location precision. Only "approximate" is supported.

            - `city: optional string or null`

              City name.

              minLength: 1, maxLength: 255

            - `country: optional string or null`

              Two-letter ISO 3166-1 country code, uppercase.

              pattern: ^[A-Z]{2}$

            - `region: optional string or null`

              Region or state name.

              minLength: 1, maxLength: 255

            - `timezone: optional string or null`

              IANA timezone identifier, e.g. "America/Los_Angeles".

              minLength: 1, maxLength: 255

      - `default_config: BetaManagedAgentsAgentToolsetDefaultConfig`

        Resolved default configuration for agent tools.

        - `enabled: boolean`

        - `permission_policy: BetaManagedAgentsAlwaysAllowPolicy or BetaManagedAgentsAlwaysAskPolicy or BetaManagedAgentsAutoPolicy`

          Permission policy for tool execution.

          - `BetaManagedAgentsAlwaysAllowPolicy object`

            Tool calls are automatically approved without user confirmation.

          - `BetaManagedAgentsAlwaysAskPolicy object`

            Tool calls require user confirmation before execution.

          - `BetaManagedAgentsAutoPolicy object`

            The server decides each tool call individually: it judges, from the tool, its input, and the session content so far, whether the call is safe to execute or high-risk, and evaluates it to allow when judged safe and to deny when judged high-risk. A call the server cannot reach a judgement on evaluates to ask, or for some causes to deny, for example when the organization is out of credits or has reached a spend limit.

    - `BetaManagedAgentsMCPToolset object`

      - `type: "mcp_toolset"`

      - `configs: array of BetaManagedAgentsMCPToolConfig`

        - `enabled: boolean`

        - `name: string`

        - `permission_policy: BetaManagedAgentsAlwaysAllowPolicy or BetaManagedAgentsAlwaysAskPolicy or BetaManagedAgentsAutoPolicy`

          Permission policy for tool execution.

          - `BetaManagedAgentsAlwaysAllowPolicy object`

            Tool calls are automatically approved without user confirmation.

          - `BetaManagedAgentsAlwaysAskPolicy object`

            Tool calls require user confirmation before execution.

          - `BetaManagedAgentsAutoPolicy object`

            The server decides each tool call individually: it judges, from the tool, its input, and the session content so far, whether the call is safe to execute or high-risk, and evaluates it to allow when judged safe and to deny when judged high-risk. A call the server cannot reach a judgement on evaluates to ask, or for some causes to deny, for example when the organization is out of credits or has reached a spend limit.

      - `default_config: BetaManagedAgentsMCPToolsetDefaultConfig`

        Resolved default configuration for all tools from an MCP server.

        - `enabled: boolean`

        - `permission_policy: BetaManagedAgentsAlwaysAllowPolicy or BetaManagedAgentsAlwaysAskPolicy or BetaManagedAgentsAutoPolicy`

          Permission policy for tool execution.

          - `BetaManagedAgentsAlwaysAllowPolicy object`

            Tool calls are automatically approved without user confirmation.

          - `BetaManagedAgentsAlwaysAskPolicy object`

            Tool calls require user confirmation before execution.

          - `BetaManagedAgentsAutoPolicy object`

            The server decides each tool call individually: it judges, from the tool, its input, and the session content so far, whether the call is safe to execute or high-risk, and evaluates it to allow when judged safe and to deny when judged high-risk. A call the server cannot reach a judgement on evaluates to ask, or for some causes to deny, for example when the organization is out of credits or has reached a spend limit.

      - `mcp_server_name: string`

    - `BetaManagedAgentsCustomTool object`

      A custom tool as returned in API responses.

      - `type: "custom"`

      - `description: string`

      - `input_schema: BetaManagedAgentsCustomToolInputSchema`

        JSON Schema for custom tool input parameters.

        - `type: "object"`

        - `properties: optional map[unknown] or null`

        - `required: optional array of string or null`

      - `name: string`

      - `permission_policy: optional BetaManagedAgentsAlwaysAllowPolicy or BetaManagedAgentsAlwaysAskPolicy or BetaManagedAgentsAutoPolicy`

        Permission policy for this tool. Can be absent when none was set, which means always_allow.

        - `BetaManagedAgentsAlwaysAllowPolicy object`

          Tool calls are automatically approved without user confirmation.

        - `BetaManagedAgentsAlwaysAskPolicy object`

          Tool calls require user confirmation before execution.

        - `BetaManagedAgentsAutoPolicy object`

          The server decides each tool call individually: it judges, from the tool, its input, and the session content so far, whether the call is safe to execute or high-risk, and evaluates it to allow when judged safe and to deny when judged high-risk. A call the server cannot reach a judgement on evaluates to ask, or for some causes to deny, for example when the organization is out of credits or has reached a spend limit.

  - `updated_at: string`

    A timestamp in RFC 3339 format

    format: date-time

  - `version: number`

    The agent's current version. Starts at 1 and increments when the agent is modified.

    format: int32

- `next_page: optional string or null`

  Opaque cursor for the next page. Null when no more results.

#### Example

```bash
curl https://api.anthropic.com/v1/agents/$AGENT_ID/versions \
    -H 'anthropic-version: 2026-10-21' \
    -H 'anthropic-beta: managed-agents-2026-04-01' \
    -H "Authorization: Bearer $ANTHROPIC_API_KEY"
```

##### Response (200)

```json
{
  "data": [
    {
      "id": "agent_011CZkYpogX7uDKUyvBTophP",
      "archived_at": null,
      "created_at": "2026-03-15T10:00:00Z",
      "description": "A general-purpose starter agent.",
      "execution_identity": {
        "type": "service_account"
      },
      "mcp_servers": [
        {
          "name": "example-mcp",
          "type": "url",
          "url": "https://example-server.modelcontextprotocol.io/sse"
        }
      ],
      "metadata": {
        "foo": "bar"
      },
      "model": {
        "id": "claude-opus-5-5",
        "effort": {
          "type": "low"
        },
        "inference_geo": "inference_geo",
        "speed": "standard"
      },
      "multiagent": null,
      "name": "My First Agent",
      "skills": [
        {
          "skill_id": "xlsx",
          "type": "anthropic",
          "version": "1"
        },
        {
          "skill_id": "skill_011CZkZFNu9hAbo3jZPRgTmx",
          "type": "custom",
          "version": "2"
        }
      ],
      "system": "You are a general-purpose agent that can research, write code, run commands, and use connected tools to complete the user's task end to end.",
      "tools": [
        {
          "configs": [],
          "default_config": {
            "enabled": true,
            "permission_policy": {
              "type": "always_ask"
            }
          },
          "type": "agent_toolset_20260401"
        }
      ],
      "type": "agent",
      "updated_at": "2026-03-15T10:00:00Z",
      "version": 1
    }
  ],
  "next_page": "next_page"
}
```

#### Example (Claude Platform on AWS)

```bash
curl https://aws-external-anthropic.$AWS_REGION.api.aws/v1/agents/$AGENT_ID/versions \
    -H 'anthropic-version: 2026-10-21' \
    -H 'anthropic-beta: managed-agents-2026-04-01' \
    --aws-sigv4 "aws:amz:$AWS_REGION:aws-external-anthropic" \
    --user "$AWS_ACCESS_KEY_ID:$AWS_SECRET_ACCESS_KEY" \
    -H "x-amz-security-token: $AWS_SESSION_TOKEN" \
    -H "anthropic-workspace-id: $ANTHROPIC_AWS_WORKSPACE_ID"
```

#### Example (Google Cloud, Anthropic managed)

```bash
curl https://claude.googleapis.com/v1/projects/$ANTHROPIC_GOOGLE_CLOUD_PROJECT/locations/global/workspaces/$ANTHROPIC_GOOGLE_CLOUD_WORKSPACE_ID/invoke/v1/agents/$AGENT_ID/versions \
    -H 'anthropic-version: 2026-10-21' \
    -H 'anthropic-beta: managed-agents-2026-04-01' \
    -H "Authorization: Bearer $(gcloud auth application-default print-access-token)"
```