---
title: Analytics
url: https://platform.claude.com/docs/en/api/beta/organization/analytics
---

# Analytics

## Domain types

### Beta Analytics Actor

- `BetaAnalyticsActor = BetaAnalyticsReportUserActor or BetaAnalyticsServiceAccountActor or BetaAnalyticsFederatedActor or BetaAnalyticsAPIActor`

  - `BetaAnalyticsReportUserActor object`

    - `type: "user_actor"`

      Actor type. Always `"user_actor"`.

    - `deleted: boolean`

      True when the account has been deleted, or when the user is no longer a member of the organization or its associated organizations (for example, their membership was removed or they were deprovisioned via your identity provider). `email_address` and `name` follow the rules described on those fields. The `user_id` is still populated for reconciliation.

    - `email_address: string or null`

      The user's current email address, including for most users who are no longer members of the organization. Null when the account has been deleted and for system-minted service accounts. Can also be withheld (null) for a user who is no longer a member.

    - `name: string or null`

      The user's current full name. `"Deleted User"` when the account has been deleted, or when the user is no longer a member and the organization hides removed users' names. Otherwise null when the user has not set one, or when `email_address` is withheld.

    - `user_id: string`

      Tagged user ID.

  - `BetaAnalyticsServiceAccountActor object`

    - `type: "service_account_actor"`

    - `service_account_id: string`

      Tagged service account ID.

  - `BetaAnalyticsFederatedActor object`

    - `type: "federated_actor"`

    - `provider: BetaAnalyticsFederatedActorProvider`

      The trusted provider that asserted the caller's identity.

      - `BetaAnalyticsFederatedActorAWSProvider object`

        - `type: "aws"`

        - `account_id: string`

          The AWS account the organization is bound to.

        - `signed_principal: string`

          The AWS-signed ARN of the IAM principal that made the requests.

      - `BetaAnalyticsFederatedActorAzureProvider object`

        - `type: "azure"`

        - `subscription_id: string`

          The Azure subscription the organization is bound to.

      - `BetaAnalyticsFederatedActorGCPProvider object`

        - `type: "gcp"`

        - `project_number: string`

          The Google Cloud project the organization is bound to.

      - `BetaAnalyticsFederatedActorOIDCProvider object`

        - `type: "oidc"`

        - `issuer: string or null`

          The federation issuer's URL.

    - `subject: string or null`

      The provider's identifier for the caller: on `aws`, the IAM principal ARN (one role is one actor across its sessions); on `gcp`, the caller's IAM principal identifier as Google Cloud reports it, such as `serviceAccount:<email>`, `user:<email>`, or a `principal://...` URI.

  - `BetaAnalyticsAPIActor object`

    - `type: "api_actor"`

    - `api_key_id: string`

      Tagged API key ID.

### Beta Analytics Actor Type

- `BetaAnalyticsActorType = "api_actor" or "federated_actor" or "service_account_actor" or "user_actor"`

  Kind of identity a row's usage is attributed to.

  - `"api_actor"`

  - `"federated_actor"`

  - `"service_account_actor"`

  - `"user_actor"`

### Beta Analytics API Actor

- `BetaAnalyticsAPIActor object`

  - `type: "api_actor"`

  - `api_key_id: string`

    Tagged API key ID.

### Beta Analytics Artifact Activity

- `BetaAnalyticsArtifactActivity object`

  Artifact-creation activity for one (`artifact_type`, `is_shared`) bucket
  on a given day.

  Artifacts form a small finite cube — the canonical MIME type (8 values incl.
  `other`) crossed with shared-vs-private — so the response is the full set of
  non-empty buckets, not a ranked/paginated list. Claude Code and Cowork
  artifacts report under `text/html` and are counted from 2026-08-17
  onward; earlier days contain claude.ai chat artifacts only. With
  `group_by[]=product` / `user_id` / `rbac_group_id` each row is further
  split by the flat group keys and counts are scoped to that cut.

  - `artifact_type: string`

    Canonical artifact MIME type (e.g. `text/markdown`, `application/vnd.ant.react`, `image/svg+xml`), or `other`. Claude Code and Cowork artifacts report as `text/html`.

  - `artifacts_created_count: number`

    Number of artifacts created in this bucket on the requested day

  - `distinct_user_count: number`

    Number of distinct users who created artifacts in this bucket on the requested day

  - `is_shared: boolean`

    Whether the artifacts in this bucket have ever been shared (a Claude Code / Cowork artifact is shared once anyone beyond its creator may open it: named members, the whole organization, or anyone with the link).

  - `published_artifacts_created_count: number`

    Number of those artifacts that have been published (for Claude Code / Cowork artifacts: open to anyone with the link); never exceeds `artifacts_created_count`

  - `product: optional string or null`

    Product that produced this row's activity: one of `chat`, `claude_code`, `cowork`, `office_agent`, or `chat_cowork_unified` (Chat and Cowork unified). These are the canonical Cost & Usage product names; an `office_agent` row's per-surface breakdown is in its `office_metrics`. On `/plugins` only `cowork`, `claude_code` and `chat_cowork_unified` occur (the only surfaces with plugin attribution); on `/artifacts` only `chat`, `claude_code`, `cowork` and `chat_cowork_unified` occur (the surfaces that create artifacts); `/apps/chat/projects` does not support the product dimension (a `product` entry in `group_by[]` or `filter[]` there is rejected). Present only when the request grouped by `product`.

  - `rbac_group_id: optional string or null`

    Tagged RBAC group identifier (`rbac_group_...`), matching the spend-limits API spelling. Present only when the request grouped by `rbac_group_id`.

  - `rbac_group_name: optional string or null`

    Resolved RBAC group display name, alongside `rbac_group_id` when name resolution is available. Null if the group has been deleted or its name could not be resolved; `rbac_group_id` remains the stable key.

  - `user_id: optional string or null`

    Tagged user identifier (e.g. `user_...`). Present only when the request grouped by `user_id`.

### Beta Analytics Artifact Group By

- `BetaAnalyticsArtifactGroupBy = "product" or "rbac_group_id" or "user_id"`

  A dimension to group artifact activity by.

  - `"product"`

  - `"rbac_group_id"`

  - `"user_id"`

### Beta Analytics Chat Cowork Unified Chat Metrics

- `BetaAnalyticsChatCoworkUnifiedChatMetrics object`

  Chat activity recorded while members had Chat and Cowork unified turned
  on.

  - `connectors_used_count: number`

    Same measure as `chat_metrics.connectors_used_count`, for activity recorded while members had Chat and Cowork unified turned on.

  - `distinct_artifacts_created_count: number`

    Same measure as `chat_metrics.distinct_artifacts_created_count`, for activity recorded while members had Chat and Cowork unified turned on. Exact in date-range mode: a creation belongs to exactly one day, so the per-day counts never overlap and their sum over the window is the exact count of distinct creations in it.

  - `distinct_connectors_used_count: number or null`

    Same measure as `chat_metrics.distinct_connectors_used_count`, for activity recorded while members had Chat and Cowork unified turned on. Approximate (typical error <2%) in date-range mode. Null on aggregated rows where a distinct count cannot be computed.

  - `distinct_conversation_count: number or null`

    Number of distinct chat conversations the user participated in while they had Chat and Cowork unified turned on. A chat can be left out on a day when all its messages count in `sessions.message_count`. Approximate (typical error <2%) in date-range mode. Null on aggregated rows where a distinct count cannot be computed.

  - `distinct_files_uploaded_count: number or null`

    Number of distinct files linked to the user while they had Chat and Cowork unified turned on, such as files they upload and images Claude's tools return while it works. Unlike `chat_metrics.distinct_files_uploaded_count`, it often includes files Claude delivers to them in Chat. Long text pasted into Chat usually counts as one file. Approximate (typical error <2%) in date-range mode. Null on aggregated rows where a distinct count cannot be computed.

  - `distinct_projects_created_count: number`

    Same measure as `chat_metrics.distinct_projects_created_count`, for activity recorded while members had Chat and Cowork unified turned on. Exact in date-range mode: a creation belongs to exactly one day, so the per-day counts never overlap and their sum over the window is the exact count of distinct creations in it.

  - `distinct_projects_used_count: number or null`

    Same measure as `chat_metrics.distinct_projects_used_count`, for activity recorded while members had Chat and Cowork unified turned on. Approximate (typical error <2%) in date-range mode. Null on aggregated rows where a distinct count cannot be computed.

  - `distinct_shared_artifacts_viewed_count: number or null`

    Always null: shared-artifact views are not currently measured.

  - `distinct_skills_used_count: number or null`

    Same measure as `chat_metrics.distinct_skills_used_count`, for activity recorded while members had Chat and Cowork unified turned on. Approximate (typical error <2%) in date-range mode. Null on aggregated rows where a distinct count cannot be computed.

  - `message_count: number`

    Number of chat messages sent while members had Chat and Cowork unified
    turned on. A chat can start counting as a Cowork session, for example when
    Claude runs code or edits a file in it. Later messages in that chat can then
    count in `sessions.message_count` instead of here. So don't compare this
    count directly with `chat_metrics.message_count`.

  - `shared_conversations_viewed_count: number`

    Same measure as `chat_metrics.shared_conversations_viewed_count`, for activity recorded while members had Chat and Cowork unified turned on.

  - `thinking_message_count: number`

    Number of chat messages that used extended thinking while members had
    Chat and Cowork unified turned on. It leaves out messages that count in
    `sessions.message_count`, and `sessions` has no thinking count.

### Beta Analytics Chat Cowork Unified Metrics

- `BetaAnalyticsChatCoworkUnifiedMetrics object`

  Activity in Chat and Cowork unified for one user on one day: `chat` holds
  chat activity and `sessions` holds Cowork session activity.

  - `chat: BetaAnalyticsChatCoworkUnifiedChatMetrics`

    Chat activity recorded while members had Chat and Cowork unified turned
    on.

    - `connectors_used_count: number`

      Same measure as `chat_metrics.connectors_used_count`, for activity recorded while members had Chat and Cowork unified turned on.

    - `distinct_artifacts_created_count: number`

      Same measure as `chat_metrics.distinct_artifacts_created_count`, for activity recorded while members had Chat and Cowork unified turned on. Exact in date-range mode: a creation belongs to exactly one day, so the per-day counts never overlap and their sum over the window is the exact count of distinct creations in it.

    - `distinct_connectors_used_count: number or null`

      Same measure as `chat_metrics.distinct_connectors_used_count`, for activity recorded while members had Chat and Cowork unified turned on. Approximate (typical error <2%) in date-range mode. Null on aggregated rows where a distinct count cannot be computed.

    - `distinct_conversation_count: number or null`

      Number of distinct chat conversations the user participated in while they had Chat and Cowork unified turned on. A chat can be left out on a day when all its messages count in `sessions.message_count`. Approximate (typical error <2%) in date-range mode. Null on aggregated rows where a distinct count cannot be computed.

    - `distinct_files_uploaded_count: number or null`

      Number of distinct files linked to the user while they had Chat and Cowork unified turned on, such as files they upload and images Claude's tools return while it works. Unlike `chat_metrics.distinct_files_uploaded_count`, it often includes files Claude delivers to them in Chat. Long text pasted into Chat usually counts as one file. Approximate (typical error <2%) in date-range mode. Null on aggregated rows where a distinct count cannot be computed.

    - `distinct_projects_created_count: number`

      Same measure as `chat_metrics.distinct_projects_created_count`, for activity recorded while members had Chat and Cowork unified turned on. Exact in date-range mode: a creation belongs to exactly one day, so the per-day counts never overlap and their sum over the window is the exact count of distinct creations in it.

    - `distinct_projects_used_count: number or null`

      Same measure as `chat_metrics.distinct_projects_used_count`, for activity recorded while members had Chat and Cowork unified turned on. Approximate (typical error <2%) in date-range mode. Null on aggregated rows where a distinct count cannot be computed.

    - `distinct_shared_artifacts_viewed_count: number or null`

      Always null: shared-artifact views are not currently measured.

    - `distinct_skills_used_count: number or null`

      Same measure as `chat_metrics.distinct_skills_used_count`, for activity recorded while members had Chat and Cowork unified turned on. Approximate (typical error <2%) in date-range mode. Null on aggregated rows where a distinct count cannot be computed.

    - `message_count: number`

      Number of chat messages sent while members had Chat and Cowork unified
      turned on. A chat can start counting as a Cowork session, for example when
      Claude runs code or edits a file in it. Later messages in that chat can then
      count in `sessions.message_count` instead of here. So don't compare this
      count directly with `chat_metrics.message_count`.

    - `shared_conversations_viewed_count: number`

      Same measure as `chat_metrics.shared_conversations_viewed_count`, for activity recorded while members had Chat and Cowork unified turned on.

    - `thinking_message_count: number`

      Number of chat messages that used extended thinking while members had
      Chat and Cowork unified turned on. It leaves out messages that count in
      `sessions.message_count`, and `sessions` has no thinking count.

  - `sessions: BetaAnalyticsChatCoworkUnifiedSessionsMetrics`

    Cowork session activity recorded while members had Chat and Cowork
    unified turned on.

    - `action_count: number`

      Same measure as `cowork_metrics.action_count`, for activity recorded while members had Chat and Cowork unified turned on.

    - `artifacts_created_count: number`

      Same measure as `cowork_metrics.artifacts_created_count`, for activity recorded while members had Chat and Cowork unified turned on. Exact in date-range mode: a creation belongs to exactly one day, so the per-day counts never overlap and their sum over the window is the exact count of distinct creations in it.

    - `connectors_used_count: number`

      Same measure as `cowork_metrics.connectors_used_count`, for activity recorded while members had Chat and Cowork unified turned on.

    - `dispatch_turn_count: number`

      Same measure as `cowork_metrics.dispatch_turn_count`, for activity recorded while members had Chat and Cowork unified turned on.

    - `distinct_connectors_used_count: number or null`

      Same measure as `cowork_metrics.distinct_connectors_used_count`, for activity recorded while members had Chat and Cowork unified turned on. Approximate (typical error <2%) in date-range mode. Null on aggregated rows where a distinct count cannot be computed.

    - `distinct_plugins_used_count: number or null`

      Same measure as `cowork_metrics.distinct_plugins_used_count`, for activity recorded while members had Chat and Cowork unified turned on. Approximate (typical error <2%) in date-range mode. Null on aggregated rows where a distinct count cannot be computed.

    - `distinct_session_count: number or null`

      Same measure as `cowork_metrics.distinct_session_count`, for activity recorded while members had Chat and Cowork unified turned on. Approximate (typical error <2%) in date-range mode. Null on aggregated rows where a distinct count cannot be computed.

    - `distinct_skills_used_count: number or null`

      Same measure as `cowork_metrics.distinct_skills_used_count`, for activity recorded while members had Chat and Cowork unified turned on. Approximate (typical error <2%) in date-range mode. Null on aggregated rows where a distinct count cannot be computed.

    - `edit_tool_count: number or null`

      Same measure as `cowork_metrics.edit_tool_count`, for activity recorded while members had Chat and Cowork unified turned on.

    - `file_edit_count: number or null`

      Same measure as `cowork_metrics.file_edit_count`, for activity recorded while members had Chat and Cowork unified turned on.

    - `message_count: number`

      Same measure as `cowork_metrics.message_count`, for activity recorded while members had Chat and Cowork unified turned on.

    - `multi_edit_tool_count: number or null`

      Same measure as `cowork_metrics.multi_edit_tool_count`, for activity recorded while members had Chat and Cowork unified turned on. Claude no longer has a multi-edit tool, so expect 0 when not null; each edit is now a separate Edit tool call, counted in `edit_tool_count` and `file_edit_count`.

    - `notebook_edit_tool_count: number or null`

      Same measure as `cowork_metrics.notebook_edit_tool_count`, for activity recorded while members had Chat and Cowork unified turned on.

    - `plugins_used_count: number or null`

      Same measure as `cowork_metrics.plugins_used_count`, for activity recorded while members had Chat and Cowork unified turned on.

    - `sessions_with_file_edits_count: number or null`

      Same measure as `cowork_metrics.sessions_with_file_edits_count`, for activity recorded while members had Chat and Cowork unified turned on. Approximate (typical error <2%) in date-range mode. Null on aggregated rows where a distinct count cannot be computed.

    - `skills_used_count: number`

      Same measure as `cowork_metrics.skills_used_count`, for activity recorded while members had Chat and Cowork unified turned on.

    - `write_tool_count: number or null`

      Same measure as `cowork_metrics.write_tool_count`, for activity recorded while members had Chat and Cowork unified turned on.

### Beta Analytics Chat Cowork Unified Sessions Metrics

- `BetaAnalyticsChatCoworkUnifiedSessionsMetrics object`

  Cowork session activity recorded while members had Chat and Cowork
  unified turned on.

  - `action_count: number`

    Same measure as `cowork_metrics.action_count`, for activity recorded while members had Chat and Cowork unified turned on.

  - `artifacts_created_count: number`

    Same measure as `cowork_metrics.artifacts_created_count`, for activity recorded while members had Chat and Cowork unified turned on. Exact in date-range mode: a creation belongs to exactly one day, so the per-day counts never overlap and their sum over the window is the exact count of distinct creations in it.

  - `connectors_used_count: number`

    Same measure as `cowork_metrics.connectors_used_count`, for activity recorded while members had Chat and Cowork unified turned on.

  - `dispatch_turn_count: number`

    Same measure as `cowork_metrics.dispatch_turn_count`, for activity recorded while members had Chat and Cowork unified turned on.

  - `distinct_connectors_used_count: number or null`

    Same measure as `cowork_metrics.distinct_connectors_used_count`, for activity recorded while members had Chat and Cowork unified turned on. Approximate (typical error <2%) in date-range mode. Null on aggregated rows where a distinct count cannot be computed.

  - `distinct_plugins_used_count: number or null`

    Same measure as `cowork_metrics.distinct_plugins_used_count`, for activity recorded while members had Chat and Cowork unified turned on. Approximate (typical error <2%) in date-range mode. Null on aggregated rows where a distinct count cannot be computed.

  - `distinct_session_count: number or null`

    Same measure as `cowork_metrics.distinct_session_count`, for activity recorded while members had Chat and Cowork unified turned on. Approximate (typical error <2%) in date-range mode. Null on aggregated rows where a distinct count cannot be computed.

  - `distinct_skills_used_count: number or null`

    Same measure as `cowork_metrics.distinct_skills_used_count`, for activity recorded while members had Chat and Cowork unified turned on. Approximate (typical error <2%) in date-range mode. Null on aggregated rows where a distinct count cannot be computed.

  - `edit_tool_count: number or null`

    Same measure as `cowork_metrics.edit_tool_count`, for activity recorded while members had Chat and Cowork unified turned on.

  - `file_edit_count: number or null`

    Same measure as `cowork_metrics.file_edit_count`, for activity recorded while members had Chat and Cowork unified turned on.

  - `message_count: number`

    Same measure as `cowork_metrics.message_count`, for activity recorded while members had Chat and Cowork unified turned on.

  - `multi_edit_tool_count: number or null`

    Same measure as `cowork_metrics.multi_edit_tool_count`, for activity recorded while members had Chat and Cowork unified turned on. Claude no longer has a multi-edit tool, so expect 0 when not null; each edit is now a separate Edit tool call, counted in `edit_tool_count` and `file_edit_count`.

  - `notebook_edit_tool_count: number or null`

    Same measure as `cowork_metrics.notebook_edit_tool_count`, for activity recorded while members had Chat and Cowork unified turned on.

  - `plugins_used_count: number or null`

    Same measure as `cowork_metrics.plugins_used_count`, for activity recorded while members had Chat and Cowork unified turned on.

  - `sessions_with_file_edits_count: number or null`

    Same measure as `cowork_metrics.sessions_with_file_edits_count`, for activity recorded while members had Chat and Cowork unified turned on. Approximate (typical error <2%) in date-range mode. Null on aggregated rows where a distinct count cannot be computed.

  - `skills_used_count: number`

    Same measure as `cowork_metrics.skills_used_count`, for activity recorded while members had Chat and Cowork unified turned on.

  - `write_tool_count: number or null`

    Same measure as `cowork_metrics.write_tool_count`, for activity recorded while members had Chat and Cowork unified turned on.

### Beta Analytics Chat Metrics

- `BetaAnalyticsChatMetrics object`

  Claude.ai activity metrics for a single user on a given day.

  - `connectors_used_count: number`

    Number of MCP connector invocations.

  - `distinct_artifacts_created_count: number`

    Number of distinct artifacts created. Exact in date-range mode: a creation belongs to exactly one day, so the per-day counts never overlap and their sum over the window is the exact count of distinct creations in it.

  - `distinct_connectors_used_count: number or null`

    Distinct claude.ai connectors this user used. Excludes calls whose connector could not be identified and all calls from organizations with zero data retention. Approximate (typical error <2%) in date-range mode. Null on aggregated rows where a distinct count cannot be computed.

  - `distinct_conversation_count: number or null`

    Number of distinct conversations the user participated in. Approximate (typical error <2%) in date-range mode. Null on aggregated rows where a distinct count cannot be computed.

  - `distinct_files_uploaded_count: number or null`

    Number of distinct files linked to the user. This includes files they upload and images Claude's tools return while it works, but usually not files Claude delivers to them in Chat. An image or PDF uploaded to a chat while code execution and file creation is on often counts as two files. Long text pasted into Chat usually counts as one file. Approximate (typical error <2%) in date-range mode. Null on aggregated rows where a distinct count cannot be computed.

  - `distinct_projects_created_count: number`

    Number of distinct projects created. Exact in date-range mode: a creation belongs to exactly one day, so the per-day counts never overlap and their sum over the window is the exact count of distinct creations in it.

  - `distinct_projects_used_count: number or null`

    Number of distinct projects used. Approximate (typical error <2%) in date-range mode. Null on aggregated rows where a distinct count cannot be computed.

  - `distinct_shared_artifacts_viewed_count: number or null`

    Number of distinct shared artifacts the user viewed. Approximate (typical error <2%) in date-range mode. Null on aggregated rows where a distinct count cannot be computed.

  - `distinct_skills_used_count: number or null`

    Number of distinct skills used. Approximate (typical error <2%) in date-range mode. Null on aggregated rows where a distinct count cannot be computed.

  - `message_count: number`

    Number of messages sent

  - `shared_conversations_viewed_count: number`

    Number of times the user opened a shared conversation in a project

  - `thinking_message_count: number`

    Number of messages that used extended thinking

### Beta Analytics Claude Code Metrics

- `BetaAnalyticsClaudeCodeMetrics object`

  Claude Code activity metrics for a single user on a given day.

  - `core_metrics: BetaAnalyticsCoreCodeMetrics`

    Core Claude Code activity metrics for a single user on a given day.

    - `artifacts_created_count: number`

      Number of artifacts created in Claude Code sessions: an artifact counts once, on the day a session first saves it. Counted from 2026-08-17; 0 on earlier days. Exact in date-range mode: a creation belongs to exactly one day, so the per-day counts never overlap and their sum over the window is the exact count of distinct creations in it.

    - `commit_count: number`

      Number of commits made via Claude Code

    - `distinct_session_count: number or null`

      Number of distinct Claude Code sessions. On aggregated rows and in date-range mode: summed per-day distinct counts. A session essentially never spans a UTC day, so the sum is in practice the true distinct count.

    - `lines_of_code: BetaAnalyticsLinesOfCode`

      Lines of code added and removed via Claude Code.

      - `added_count: number`

        Lines of code added

      - `removed_count: number`

        Lines of code removed

    - `pull_request_count: number`

      Number of pull requests created via Claude Code

  - `tool_actions: BetaAnalyticsToolActions`

    Per-tool accepted/rejected counts for Claude Code file modification tools.

    - `edit_tool: BetaAnalyticsToolActionCounts`

      Accepted/rejected counts for a single Claude Code tool type.

      - `accepted_count: number`

        Number of tool proposals accepted

      - `rejected_count: number`

        Number of tool proposals rejected

    - `multi_edit_tool: BetaAnalyticsToolActionCounts`

      Accepted/rejected counts for a single Claude Code tool type.

    - `notebook_edit_tool: BetaAnalyticsToolActionCounts`

      Accepted/rejected counts for a single Claude Code tool type.

    - `write_tool: BetaAnalyticsToolActionCounts`

      Accepted/rejected counts for a single Claude Code tool type.

### Beta Analytics Claude Tag Category

- `BetaAnalyticsClaudeTagCategory = "dm" or "engaged" or "monitoring" or 2 more`

  - `"dm"`

  - `"engaged"`

  - `"monitoring"`

  - `"proactive"`

  - `"scheduled"`

### Beta Analytics Claude Tag Metrics

- `BetaAnalyticsClaudeTagMetrics object`

  Claude Tag activity metrics for a single linked user on a given day.

  - `active_day_count: number or null`

    1 on a day the user was active in Claude Tag in Slack, otherwise 0. Summed over the window in date-range mode, so it is the number of active days; on grouped rows, the total of each member's active days. Null when Claude Tag data cannot be read for the request. Otherwise, 0 on a row filtered by project, and null on any other row when no covered day was measured.

  - `active_message_count: number or null`

    Number of the user's Slack messages that made them active: @-mentions, direct messages, group direct message asks, and thread posts Claude answered. Other messages are not counted. Null when Claude Tag data cannot be read for the request. Otherwise, 0 on a row filtered by project, and null on any other row when no covered day was measured.

### Beta Analytics Connector Activity

- `BetaAnalyticsConnectorActivity object`

  Per-connector activity data for a given day.

  - `chat_metrics: BetaAnalyticsConnectorChatMetrics`

    Claude.ai activity metrics for a single connector on a given day.

    - `distinct_conversation_connector_used_count: number or null`

      Number of distinct conversations in which the connector was used. Approximate (typical error <2%) in date-range mode. Null on aggregated rows where a distinct count cannot be computed.

  - `claude_code_metrics: BetaAnalyticsConnectorClaudeCodeMetrics`

    Claude Code activity metrics for a single connector on a given day.

    - `distinct_session_connector_used_count: number or null`

      Number of distinct Claude Code sessions in which the connector was used. Approximate (typical error <2%) in date-range mode. Null on aggregated rows where a distinct count cannot be computed.

  - `connector_display_name: string or null`

    Human-readable display name for rows whose `connector_name` is an opaque connector id rather than a readable name, resolved at request time from the organization's connectors (including connectors that have since been removed). `connector_name` remains the row's stable key for sorting and pagination, and `filter[]=connector_name:{value}` also matches these rows by display name. Display names are not unique, and the same connector's claude.ai usage can appear under a separate row with a readable `connector_name`. Null when `connector_name` is already a readable name, when the id cannot be resolved to one of the organization's connectors, or when display-name resolution is not enabled for this organization.

  - `connector_name: string`

    Name of the connector. Some rows carry an opaque connector id here instead of a readable name; `connector_display_name` holds the resolved name for those rows.

  - `cowork_metrics: BetaAnalyticsConnectorCoworkMetrics`

    Cowork activity metrics for a single connector on a given day.

    - `distinct_session_connector_used_count: number or null`

      Number of distinct Cowork sessions in which the connector was used. Approximate (typical error <2%) in date-range mode. Null on aggregated rows where a distinct count cannot be computed.

  - `distinct_user_count: number`

    Number of distinct users who used the connector on the requested day, or, in date-range mode, over the requested window — recomputed as an exact distinct count over the window, never a sum of per-day values.

  - `individual_auth_distinct_user_count: number or null`

    Number of distinct users whose use of this connector on the requested day ran on their own individual credential, connected through their own consent flow. Companion bucket to `managed_auth_distinct_user_count`, which carries the measurement, attribution, and null rules. Users whose requests used no stored credential count in neither bucket.

  - `managed_auth_distinct_user_count: number or null`

    Number of distinct users whose use of this connector on the requested day ran on Enterprise Managed Auth (an organization-managed credential provisioned through the organization's identity provider), read from the token record each request used. Null, never 0, when managed-auth reporting is not enabled for the organization, the value cannot be attributed to the row, no credentialed requests and no managed-token mint events (a managed credential being provisioned for a user's use of the connector) were observed that day, or the day predates 2026-07-01, the first day the backing data exists (forward-only data, no backfill). When credentialed requests or mint events were observed and attributed, both managed-auth fields populate, reporting 0 for a bucket with no users; the two counts are independent, not a partition — a user whose requests that day used both kinds of credential counts in both. Mint events carry user but not surface attribution, so they count as observed auth activity on `user_id` and `rbac_group_id` cuts — attributed to the user the credential was provisioned for — but never on a cut that references `product` (group or filter). Date-range rollup mode (`starting_date`/`ending_date`) computes both fields exactly over the window — distinct users with at least one qualifying day — when the whole window starts on or after 2026-07-01, with the null-versus-0 and mint-event rules applying with the window in place of the day; a range starting earlier reports every managed-auth field as null, never a partial-window value.

  - `office_metrics: BetaAnalyticsConnectorOfficeMetrics`

    Office Agent activity metrics for a single connector on a given day, broken out by Office product.

    - `excel: BetaAnalyticsConnectorOfficeProductMetrics`

      Office Agent activity metrics for a single connector on a given day within one Office product.

      - `distinct_session_connector_used_count: number or null`

        Number of distinct Office Agent sessions in which the connector was used. Approximate (typical error <2%) in date-range mode. Null on aggregated rows where a distinct count cannot be computed.

    - `outlook: BetaAnalyticsConnectorOfficeProductMetrics`

      Office Agent activity metrics for a single connector on a given day within one Office product.

    - `powerpoint: BetaAnalyticsConnectorOfficeProductMetrics`

      Office Agent activity metrics for a single connector on a given day within one Office product.

    - `word: BetaAnalyticsConnectorOfficeProductMetrics`

      Office Agent activity metrics for a single connector on a given day within one Office product.

  - `read_call_count: number or null`

    Number of connector tool calls on the requested day whose trusted read-only annotation marked them read-only. Call count, not distinct users. Every call recorded on a classified surface lands in exactly one of `read_call_count`, `write_call_count`, or `unclassified_call_count`, so the three sum to the day's classified calls. Classification is forward-only per surface: claude.ai from 2026-06-01, Claude Code from 2026-05-30, Claude in Office from 2026-05-29, Cowork from 2026-06-02 (Cowork clients predating annotation forwarding land in `unclassified_call_count`). Null, never 0, when the value cannot be stated: the read/write split is not enabled for this organization, or the day predates 2026-05-29. For a date-range total, sum the per-day values, but treat a window that extends before 2026-05-29 as null rather than summing only its covered days — date-range rollup mode (`starting_date`/`ending_date`) applies both rules server-side.

  - `unclassified_call_count: number or null`

    Number of connector tool calls on the requested day with no trusted read-only annotation — the annotation is optional in the MCP spec and is discarded when connector access controls are active, so unclassified calls are common. This field shows how much of the day's classified activity the read/write split actually covers. Call count, not distinct users. One of the three call-classification buckets; see `read_call_count` for the per-surface data-start dates, null conditions, and date-range guidance.

  - `write_call_count: number or null`

    Number of connector tool calls on the requested day whose trusted read-only annotation marked them not read-only. Call count, not distinct users. One of the three call-classification buckets; see `read_call_count` for the per-surface data-start dates, null conditions, and date-range guidance.

  - `chat_cowork_unified_metrics: optional BetaAnalyticsConnectorChatCoworkUnifiedMetrics or null`

    Connector use recorded while members had Chat and Cowork unified (Cowork's features inside claude.ai chat) turned on, split into chat conversations and Cowork sessions. A count is null in date-range mode where it cannot be computed. Omitted from the response where Chat and Cowork unified is not available.

    - `chat: BetaAnalyticsConnectorChatCoworkUnifiedChatMetrics`

      A connector's use in chat conversations recorded while members had
      Chat and Cowork unified turned on.

      - `distinct_conversation_connector_used_count: number or null`

        Same measure as `chat_metrics.distinct_conversation_connector_used_count`, for activity recorded while members had Chat and Cowork unified turned on. Approximate (typical error <2%) in date-range mode. Null on aggregated rows where a distinct count cannot be computed.

    - `sessions: BetaAnalyticsConnectorChatCoworkUnifiedSessionsMetrics`

      A connector's use in Cowork sessions recorded while members had
      Chat and Cowork unified turned on.

      - `distinct_session_connector_used_count: number or null`

        Same measure as `cowork_metrics.distinct_session_connector_used_count`, for activity recorded while members had Chat and Cowork unified turned on. Approximate (typical error <2%) in date-range mode. Null on aggregated rows where a distinct count cannot be computed.

  - `product: optional string or null`

    Product that produced this row's activity: one of `chat`, `claude_code`, `cowork`, `office_agent`, or `chat_cowork_unified` (Chat and Cowork unified). These are the canonical Cost & Usage product names; an `office_agent` row's per-surface breakdown is in its `office_metrics`. On `/plugins` only `cowork`, `claude_code` and `chat_cowork_unified` occur (the only surfaces with plugin attribution); on `/artifacts` only `chat`, `claude_code`, `cowork` and `chat_cowork_unified` occur (the surfaces that create artifacts); `/apps/chat/projects` does not support the product dimension (a `product` entry in `group_by[]` or `filter[]` there is rejected). Present only when the request grouped by `product`.

  - `rbac_group_id: optional string or null`

    Tagged RBAC group identifier (`rbac_group_...`), matching the spend-limits API spelling. Present only when the request grouped by `rbac_group_id`.

  - `rbac_group_name: optional string or null`

    Resolved RBAC group display name, alongside `rbac_group_id` when name resolution is available. Null if the group has been deleted or its name could not be resolved; `rbac_group_id` remains the stable key.

  - `user_id: optional string or null`

    Tagged user identifier (e.g. `user_...`). Present only when the request grouped by `user_id`.

### Beta Analytics Connector Chat Cowork Unified Chat Metrics

- `BetaAnalyticsConnectorChatCoworkUnifiedChatMetrics object`

  A connector's use in chat conversations recorded while members had
  Chat and Cowork unified turned on.

  - `distinct_conversation_connector_used_count: number or null`

    Same measure as `chat_metrics.distinct_conversation_connector_used_count`, for activity recorded while members had Chat and Cowork unified turned on. Approximate (typical error <2%) in date-range mode. Null on aggregated rows where a distinct count cannot be computed.

### Beta Analytics Connector Chat Cowork Unified Metrics

- `BetaAnalyticsConnectorChatCoworkUnifiedMetrics object`

  A connector's use in Chat and Cowork unified on one day: `chat` holds its
  use in chat conversations and `sessions` its use in Cowork sessions.

  - `chat: BetaAnalyticsConnectorChatCoworkUnifiedChatMetrics`

    A connector's use in chat conversations recorded while members had
    Chat and Cowork unified turned on.

    - `distinct_conversation_connector_used_count: number or null`

      Same measure as `chat_metrics.distinct_conversation_connector_used_count`, for activity recorded while members had Chat and Cowork unified turned on. Approximate (typical error <2%) in date-range mode. Null on aggregated rows where a distinct count cannot be computed.

  - `sessions: BetaAnalyticsConnectorChatCoworkUnifiedSessionsMetrics`

    A connector's use in Cowork sessions recorded while members had
    Chat and Cowork unified turned on.

    - `distinct_session_connector_used_count: number or null`

      Same measure as `cowork_metrics.distinct_session_connector_used_count`, for activity recorded while members had Chat and Cowork unified turned on. Approximate (typical error <2%) in date-range mode. Null on aggregated rows where a distinct count cannot be computed.

### Beta Analytics Connector Chat Cowork Unified Sessions Metrics

- `BetaAnalyticsConnectorChatCoworkUnifiedSessionsMetrics object`

  A connector's use in Cowork sessions recorded while members had
  Chat and Cowork unified turned on.

  - `distinct_session_connector_used_count: number or null`

    Same measure as `cowork_metrics.distinct_session_connector_used_count`, for activity recorded while members had Chat and Cowork unified turned on. Approximate (typical error <2%) in date-range mode. Null on aggregated rows where a distinct count cannot be computed.

### Beta Analytics Connector Chat Metrics

- `BetaAnalyticsConnectorChatMetrics object`

  Claude.ai activity metrics for a single connector on a given day.

  - `distinct_conversation_connector_used_count: number or null`

    Number of distinct conversations in which the connector was used. Approximate (typical error <2%) in date-range mode. Null on aggregated rows where a distinct count cannot be computed.

### Beta Analytics Connector Claude Code Metrics

- `BetaAnalyticsConnectorClaudeCodeMetrics object`

  Claude Code activity metrics for a single connector on a given day.

  - `distinct_session_connector_used_count: number or null`

    Number of distinct Claude Code sessions in which the connector was used. Approximate (typical error <2%) in date-range mode. Null on aggregated rows where a distinct count cannot be computed.

### Beta Analytics Connector Cowork Metrics

- `BetaAnalyticsConnectorCoworkMetrics object`

  Cowork activity metrics for a single connector on a given day.

  - `distinct_session_connector_used_count: number or null`

    Number of distinct Cowork sessions in which the connector was used. Approximate (typical error <2%) in date-range mode. Null on aggregated rows where a distinct count cannot be computed.

### Beta Analytics Connector Group By

- `BetaAnalyticsConnectorGroupBy = "product" or "rbac_group_id" or "user_id"`

  A dimension to group connector activity by.

  - `"product"`

  - `"rbac_group_id"`

  - `"user_id"`

### Beta Analytics Connector Office Metrics

- `BetaAnalyticsConnectorOfficeMetrics object`

  Office Agent activity metrics for a single connector on a given day, broken out by Office product.

  - `excel: BetaAnalyticsConnectorOfficeProductMetrics`

    Office Agent activity metrics for a single connector on a given day within one Office product.

    - `distinct_session_connector_used_count: number or null`

      Number of distinct Office Agent sessions in which the connector was used. Approximate (typical error <2%) in date-range mode. Null on aggregated rows where a distinct count cannot be computed.

  - `outlook: BetaAnalyticsConnectorOfficeProductMetrics`

    Office Agent activity metrics for a single connector on a given day within one Office product.

  - `powerpoint: BetaAnalyticsConnectorOfficeProductMetrics`

    Office Agent activity metrics for a single connector on a given day within one Office product.

  - `word: BetaAnalyticsConnectorOfficeProductMetrics`

    Office Agent activity metrics for a single connector on a given day within one Office product.

### Beta Analytics Connector Office Product Metrics

- `BetaAnalyticsConnectorOfficeProductMetrics object`

  Office Agent activity metrics for a single connector on a given day within one Office product.

  - `distinct_session_connector_used_count: number or null`

    Number of distinct Office Agent sessions in which the connector was used. Approximate (typical error <2%) in date-range mode. Null on aggregated rows where a distinct count cannot be computed.

### Beta Analytics Context Window

- `BetaAnalyticsContextWindow = "0-200k" or "200k-1M"`

  - `"0-200k"`

  - `"200k-1M"`

### Beta Analytics Core Code Metrics

- `BetaAnalyticsCoreCodeMetrics object`

  Core Claude Code activity metrics for a single user on a given day.

  - `artifacts_created_count: number`

    Number of artifacts created in Claude Code sessions: an artifact counts once, on the day a session first saves it. Counted from 2026-08-17; 0 on earlier days. Exact in date-range mode: a creation belongs to exactly one day, so the per-day counts never overlap and their sum over the window is the exact count of distinct creations in it.

  - `commit_count: number`

    Number of commits made via Claude Code

  - `distinct_session_count: number or null`

    Number of distinct Claude Code sessions. On aggregated rows and in date-range mode: summed per-day distinct counts. A session essentially never spans a UTC day, so the sum is in practice the true distinct count.

  - `lines_of_code: BetaAnalyticsLinesOfCode`

    Lines of code added and removed via Claude Code.

    - `added_count: number`

      Lines of code added

    - `removed_count: number`

      Lines of code removed

  - `pull_request_count: number`

    Number of pull requests created via Claude Code

### Beta Analytics Cost Bucketed Result

- `BetaAnalyticsCostBucketedResult object`

  - `amount: string`

    Amount (post-discount, pre-credit) in fractional cents.

  - `claude_tag_category: BetaAnalyticsClaudeTagCategory or null`

    Claude Tag (Claude in Slack) spend category: `engaged` (a person addressed Claude in a channel or thread), `proactive` (Claude responded without being addressed), `scheduled` (a scheduled routine ran), `monitoring` (Claude watching a channel it was asked to monitor), or `dm` (direct messages with Claude). Populated only when `claude_tag_category` is in `group_by[]`; null for usage that is not Claude Tag. New categories may be added over time.

    - `"dm"`

    - `"engaged"`

    - `"monitoring"`

    - `"proactive"`

    - `"scheduled"`

  - `claude_tag_user_id: string or null`

    Slack user ID (for example `U0123ABCDEF`) of the member the Claude Tag (Claude in Slack) usage is attributed to, not a claude.ai user ID. Populated only when `claude_tag_user_id` is in `group_by[]`; null for usage that is not Claude Tag and for Claude Tag usage that is not attributed to a single user (for example `monitoring`, and `proactive` usage Claude initiated), so per-user rows can sum to less than the Claude Tag total. Cannot be combined with `group_by[]=rbac_group_id` or the `rbac_group_ids[]` filter.

  - `context_window: BetaAnalyticsContextWindow or null`

    Context-window pricing tier of the usage or cost. Null unless `context_window` is in `group_by[]`; it can also be null on grouped rows with no context-window tier, such as code execution.

    - `"0-200k"`

    - `"200k-1M"`

  - `cost_type: BetaAnalyticsCostType or null`

    Cost component when `group_by[]=cost_type`; null otherwise (amount is the combined total).

    - `"code_execution"`

    - `"tokens"`

    - `"web_search"`

  - `currency: string`

    Currency code for the cost amount. Currently always `"USD"`.

    default: USD

  - `inference_geo: "global" or "us" or null`

    Inference region of the usage or cost. Null unless `inference_geo` is in `group_by[]`; it can also be null on grouped rows where the region is not set (the rows that `inference_geos[]=not_available` matches).

    - `"global"`

    - `"us"`

  - `list_amount: string`

    List-price amount (pre-discount) in fractional cents.

  - `model: string or null`

    Model that produced the usage or cost, as a model name in the form the `models[]` filter accepts (for example, `claude-opus-5-5`). Null unless `model` is in `group_by[]`; it can also be null on grouped rows whose usage or cost is not attributed to a specific model, such as code execution or some flat fees.

  - `product: string or null`

    Product surface that produced the usage or cost. Null unless product is in `group_by[]`; it can also be null on grouped rows whose usage cannot be attributed to a known surface. Values include `chat`, `claude_code`, `cowork`, `office_agent`, `claude_in_chrome`, `claude_design`, `claude-tag`, `chat_cowork_unified`, `claude_meetings`, and `science`. `claude-tag` is Claude Tag, the Claude product in Slack. `chat_cowork_unified` is Chat and Cowork unified, Cowork's features inside claude.ai chat: chat and Cowork usage by a member who has it turned on is reported under this value instead of `chat` or `cowork`. It is accepted as a filter only where Chat and Cowork unified is available. `claude_meetings` is work that Claude Meetings runs for the organization rather than for a user account. Some of that work is reported under `claude_code` instead, including work from before the organization's reports began to show `claude_meetings`. Other Claude Meetings usage, such as Claude using a member's connectors in a meeting, is reported as a member's own usage and not under `claude_meetings`. `science` is Claude Science. Use of the Claude Science plugin in chat and Cowork can be reported under `chat`, `cowork`, or `chat_cowork_unified` instead. `cc_security_autopatch` is work that Claude Security runs for the organization. Some unattributed usage is reported as "other".

  - `rbac_group_id: string or null`

    RBAC group (team) the usage is attributed to, in the public tagged `rbac_group_...` spelling — the same spelling the activity resources use for this key, so the same team has one id across resources and it round-trips as an `rbac_group_ids[]` filter value. Populated only when `rbac_group_id` is in `group_by[]`. Any-membership semantics: a user in several groups contributes their full usage to each of those groups' rows, so the named-group rows overlap and their sum can exceed the org total. A null value is the single unassigned row: users in no group on that (UTC) day. For the true org total, run the same query without `group_by[]`.

  - `requests: number or null`

    Number of API requests in this row's scope. Null when `group_by` includes `cost_type` or `token_type` (the count has no per-component attribution; read it from the ungrouped response). For sandbox / code-execution events, this counts execution spans rather than HTTP requests (these rows surface with `product: null`).

  - `slack_channel_id: string or null`

    Slack channel the usage originated from. Populated only when `slack_channel_id` is in `group_by[]`; null for usage outside Slack, for some Claude Tag usage that has no channel recorded, and for usage recorded before channel attribution was enabled.

  - `speed: "fast" or "standard" or null`

    Inference speed mode of the usage or cost: `fast` or `standard`. Null unless `speed` is in `group_by[]`.

    - `"fast"`

    - `"standard"`

  - `token_type: BetaAnalyticsTokenType or null`

    Token type when `group_by[]=token_type` and `cost_type=tokens`; null otherwise.

    - `"cache_creation.ephemeral_1h_input_tokens"`

    - `"cache_creation.ephemeral_5m_input_tokens"`

    - `"cache_read_input_tokens"`

    - `"output_tokens"`

    - `"uncached_input_tokens"`

### Beta Analytics Cost Report Time Bucket

- `BetaAnalyticsCostReportTimeBucket object`

  - `ending_at: string`

    End of the time bucket (exclusive) in RFC 3339 format.

    format: date-time

  - `results: array of BetaAnalyticsCostBucketedResult`

    Rows for this time bucket. Empty when the bucket has no data; otherwise a single combined row when `group_by[]` is omitted, or one row per group (subject to the per-bucket group cap described on the `group_by[]` parameter).

    - `amount: string`

      Amount (post-discount, pre-credit) in fractional cents.

    - `claude_tag_category: BetaAnalyticsClaudeTagCategory or null`

      Claude Tag (Claude in Slack) spend category: `engaged` (a person addressed Claude in a channel or thread), `proactive` (Claude responded without being addressed), `scheduled` (a scheduled routine ran), `monitoring` (Claude watching a channel it was asked to monitor), or `dm` (direct messages with Claude). Populated only when `claude_tag_category` is in `group_by[]`; null for usage that is not Claude Tag. New categories may be added over time.

      - `"dm"`

      - `"engaged"`

      - `"monitoring"`

      - `"proactive"`

      - `"scheduled"`

    - `claude_tag_user_id: string or null`

      Slack user ID (for example `U0123ABCDEF`) of the member the Claude Tag (Claude in Slack) usage is attributed to, not a claude.ai user ID. Populated only when `claude_tag_user_id` is in `group_by[]`; null for usage that is not Claude Tag and for Claude Tag usage that is not attributed to a single user (for example `monitoring`, and `proactive` usage Claude initiated), so per-user rows can sum to less than the Claude Tag total. Cannot be combined with `group_by[]=rbac_group_id` or the `rbac_group_ids[]` filter.

    - `context_window: BetaAnalyticsContextWindow or null`

      Context-window pricing tier of the usage or cost. Null unless `context_window` is in `group_by[]`; it can also be null on grouped rows with no context-window tier, such as code execution.

      - `"0-200k"`

      - `"200k-1M"`

    - `cost_type: BetaAnalyticsCostType or null`

      Cost component when `group_by[]=cost_type`; null otherwise (amount is the combined total).

      - `"code_execution"`

      - `"tokens"`

      - `"web_search"`

    - `currency: string`

      Currency code for the cost amount. Currently always `"USD"`.

      default: USD

    - `inference_geo: "global" or "us" or null`

      Inference region of the usage or cost. Null unless `inference_geo` is in `group_by[]`; it can also be null on grouped rows where the region is not set (the rows that `inference_geos[]=not_available` matches).

      - `"global"`

      - `"us"`

    - `list_amount: string`

      List-price amount (pre-discount) in fractional cents.

    - `model: string or null`

      Model that produced the usage or cost, as a model name in the form the `models[]` filter accepts (for example, `claude-opus-5-5`). Null unless `model` is in `group_by[]`; it can also be null on grouped rows whose usage or cost is not attributed to a specific model, such as code execution or some flat fees.

    - `product: string or null`

      Product surface that produced the usage or cost. Null unless product is in `group_by[]`; it can also be null on grouped rows whose usage cannot be attributed to a known surface. Values include `chat`, `claude_code`, `cowork`, `office_agent`, `claude_in_chrome`, `claude_design`, `claude-tag`, `chat_cowork_unified`, `claude_meetings`, and `science`. `claude-tag` is Claude Tag, the Claude product in Slack. `chat_cowork_unified` is Chat and Cowork unified, Cowork's features inside claude.ai chat: chat and Cowork usage by a member who has it turned on is reported under this value instead of `chat` or `cowork`. It is accepted as a filter only where Chat and Cowork unified is available. `claude_meetings` is work that Claude Meetings runs for the organization rather than for a user account. Some of that work is reported under `claude_code` instead, including work from before the organization's reports began to show `claude_meetings`. Other Claude Meetings usage, such as Claude using a member's connectors in a meeting, is reported as a member's own usage and not under `claude_meetings`. `science` is Claude Science. Use of the Claude Science plugin in chat and Cowork can be reported under `chat`, `cowork`, or `chat_cowork_unified` instead. `cc_security_autopatch` is work that Claude Security runs for the organization. Some unattributed usage is reported as "other".

    - `rbac_group_id: string or null`

      RBAC group (team) the usage is attributed to, in the public tagged `rbac_group_...` spelling — the same spelling the activity resources use for this key, so the same team has one id across resources and it round-trips as an `rbac_group_ids[]` filter value. Populated only when `rbac_group_id` is in `group_by[]`. Any-membership semantics: a user in several groups contributes their full usage to each of those groups' rows, so the named-group rows overlap and their sum can exceed the org total. A null value is the single unassigned row: users in no group on that (UTC) day. For the true org total, run the same query without `group_by[]`.

    - `requests: number or null`

      Number of API requests in this row's scope. Null when `group_by` includes `cost_type` or `token_type` (the count has no per-component attribution; read it from the ungrouped response). For sandbox / code-execution events, this counts execution spans rather than HTTP requests (these rows surface with `product: null`).

    - `slack_channel_id: string or null`

      Slack channel the usage originated from. Populated only when `slack_channel_id` is in `group_by[]`; null for usage outside Slack, for some Claude Tag usage that has no channel recorded, and for usage recorded before channel attribution was enabled.

    - `speed: "fast" or "standard" or null`

      Inference speed mode of the usage or cost: `fast` or `standard`. Null unless `speed` is in `group_by[]`.

      - `"fast"`

      - `"standard"`

    - `token_type: BetaAnalyticsTokenType or null`

      Token type when `group_by[]=token_type` and `cost_type=tokens`; null otherwise.

      - `"cache_creation.ephemeral_1h_input_tokens"`

      - `"cache_creation.ephemeral_5m_input_tokens"`

      - `"cache_read_input_tokens"`

      - `"output_tokens"`

      - `"uncached_input_tokens"`

  - `starting_at: string`

    Start of the time bucket (inclusive) in RFC 3339 format.

    format: date-time

### Beta Analytics Cost Type

- `BetaAnalyticsCostType = "code_execution" or "tokens" or "web_search"`

  - `"code_execution"`

  - `"tokens"`

  - `"web_search"`

### Beta Analytics Cost Users Item

- `BetaAnalyticsCostUsersItem object`

  - `actor: BetaAnalyticsUserActor`

    The user this row's usage or cost is attributed to. Always a `user_actor`.

    - `BetaAnalyticsUserActor object`

      - `type: "user_actor"`

        Actor type. Always `"user_actor"`.

      - `deleted: boolean`

        True when the account has been deleted, or when the user is no longer a member of the organization or its associated organizations (for example, their membership was removed or they were deprovisioned via your identity provider). `email_address` and `name` follow the rules described on those fields. The `user_id` is still populated for reconciliation.

      - `email_address: string or null`

        The user's email address, including for most users who are no longer members of the organization or its associated organizations. Null when the account has been deleted and for system-minted service accounts, which have no person's mailbox behind them (check `name`). Can also be withheld (null) for a user who is no longer a member.

      - `name: string or null`

        The user's full name. Null when the user has not set a name. Returns `"Deleted User"` when the account itself has been deleted, or when the user is no longer a member of the organization or its associated organizations and the organization has chosen to hide the names of removed users. Otherwise, the name stays populated for removed users, unless `email_address` is withheld. The name is then null too. Rows for system-minted service accounts render the service name (for example, `"Claude Security"`) or null.

      - `user_id: string`

        Tagged user ID.

  - `amount: string`

    Amount (post-discount, pre-credit) in fractional cents (minor units).

  - `claude_tag_category: BetaAnalyticsClaudeTagCategory or null`

    Claude Tag (Claude in Slack) spend category: `engaged` (a person addressed Claude in a channel or thread), `proactive` (Claude responded without being addressed), `scheduled` (a scheduled routine ran), `monitoring` (Claude watching a channel it was asked to monitor), or `dm` (direct messages with Claude). Populated only when `claude_tag_category` is in `group_by[]`; null for usage that is not Claude Tag. New categories may be added over time.

    - `"dm"`

    - `"engaged"`

    - `"monitoring"`

    - `"proactive"`

    - `"scheduled"`

  - `claude_tag_user_id: string or null`

    Slack user ID (for example `U0123ABCDEF`) of the member the Claude Tag (Claude in Slack) usage is attributed to, not a claude.ai user ID. Populated only when `claude_tag_user_id` is in `group_by[]`; null for usage that is not Claude Tag and for Claude Tag usage that is not attributed to a single user (for example `monitoring`, and `proactive` usage Claude initiated), so per-user rows can sum to less than the Claude Tag total. Cannot be combined with `group_by[]=rbac_group_id` or the `rbac_group_ids[]` filter.

  - `context_window: BetaAnalyticsContextWindow or null`

    Context-window pricing tier of the usage or cost. Null unless `context_window` is in `group_by[]`; it can also be null on grouped rows with no context-window tier, such as code execution.

    - `"0-200k"`

    - `"200k-1M"`

  - `cost_type: BetaAnalyticsCostType or null`

    Cost component breakdown; null when returning the combined total.

    - `"code_execution"`

    - `"tokens"`

    - `"web_search"`

  - `currency: string`

    Currency code for the cost amount. Currently always `"USD"`.

    default: USD

  - `ending_at: string or null`

    End of the row's UTC time bucket (exclusive), as an RFC 3339 timestamp; equal to `starting_at` plus one `bucket_width`. Null unless `bucket_width` is set.

    format: date-time

  - `inference_geo: "global" or "us" or null`

    Inference region of the usage or cost. Null unless `inference_geo` is in `group_by[]`; it can also be null on grouped rows where the region is not set (the rows that `inference_geos[]=not_available` matches).

    - `"global"`

    - `"us"`

  - `list_amount: string`

    List-price amount (pre-discount) in fractional cents.

  - `model: string or null`

    Model that produced the usage or cost, as a model name in the form the `models[]` filter accepts (for example, `claude-opus-5-5`). Null unless `model` is in `group_by[]`; it can also be null on grouped rows whose usage or cost is not attributed to a specific model, such as code execution or some flat fees.

  - `product: string or null`

    Product surface that produced the usage or cost. Null unless product is in `group_by[]`; it can also be null on grouped rows whose usage cannot be attributed to a known surface. Values include `chat`, `claude_code`, `cowork`, `office_agent`, `claude_in_chrome`, `claude_design`, `claude-tag`, `chat_cowork_unified`, `claude_meetings`, and `science`. `claude-tag` is Claude Tag, the Claude product in Slack. `chat_cowork_unified` is Chat and Cowork unified, Cowork's features inside claude.ai chat: chat and Cowork usage by a member who has it turned on is reported under this value instead of `chat` or `cowork`. It is accepted as a filter only where Chat and Cowork unified is available. `claude_meetings` is work that Claude Meetings runs for the organization rather than for a user account. Some of that work is reported under `claude_code` instead, including work from before the organization's reports began to show `claude_meetings`. Other Claude Meetings usage, such as Claude using a member's connectors in a meeting, is reported as a member's own usage and not under `claude_meetings`. `science` is Claude Science. Use of the Claude Science plugin in chat and Cowork can be reported under `chat`, `cowork`, or `chat_cowork_unified` instead. `cc_security_autopatch` is work that Claude Security runs for the organization. Some unattributed usage is reported as "other".

  - `rbac_group_id: string or null`

    RBAC group (team) the usage is attributed to, in the public tagged `rbac_group_...` spelling — the same spelling the activity resources use for this key, so the same team has one id across resources and it round-trips as an `rbac_group_ids[]` filter value. Populated only when `rbac_group_id` is in `group_by[]`. Any-membership semantics: a user in several groups contributes their full usage to each of those groups' rows, so the named-group rows overlap and their sum can exceed the org total. A null value is the single unassigned row: users in no group on that (UTC) day. For the true org total, run the same query without `group_by[]`.

  - `requests: number or null`

    Number of API requests in this row's scope. Null when `group_by` includes `cost_type` or `token_type` (the count has no per-component attribution; read it from the ungrouped response). For sandbox / code-execution events, this counts execution spans rather than HTTP requests (these rows surface with `product: null`).

  - `slack_channel_id: string or null`

    Slack channel the usage originated from. Populated only when `slack_channel_id` is in `group_by[]`; null for usage outside Slack, for some Claude Tag usage that has no channel recorded, and for usage recorded before channel attribution was enabled.

  - `speed: "fast" or "standard" or null`

    Inference speed mode of the usage or cost: `fast` or `standard`. Null unless `speed` is in `group_by[]`.

    - `"fast"`

    - `"standard"`

  - `starting_at: string or null`

    Start of the row's UTC time bucket (inclusive), as an RFC 3339 timestamp. Null unless `bucket_width` is set; without `bucket_width`, each row aggregates the requested range with `starting_at` and `ending_at` each rounded down to the hour.

    format: date-time

  - `token_type: BetaAnalyticsTokenType or null`

    Token type when `cost_type` is `tokens`; null otherwise.

    - `"cache_creation.ephemeral_1h_input_tokens"`

    - `"cache_creation.ephemeral_5m_input_tokens"`

    - `"cache_read_input_tokens"`

    - `"output_tokens"`

    - `"uncached_input_tokens"`

### Beta Analytics Cowork Metrics

- `BetaAnalyticsCoworkMetrics object`

  Cowork activity metrics for a single user on a given day.

  - `action_count: number`

    Number of tool actions completed in Cowork sessions

  - `artifacts_created_count: number`

    Number of artifacts created in Cowork sessions: an artifact counts once, on the day a session first saves it. Counted from 2026-08-17; 0 on earlier days. Exact in date-range mode: a creation belongs to exactly one day, so the per-day counts never overlap and their sum over the window is the exact count of distinct creations in it.

  - `connectors_used_count: number`

    Total number of connector invocations in Cowork sessions

  - `dispatch_turn_count: number`

    Number of Dispatch (background agent) turns completed

  - `distinct_connectors_used_count: number or null`

    Number of distinct connectors used in Cowork sessions. Approximate (typical error <2%) in date-range mode. Null on aggregated rows where a distinct count cannot be computed.

  - `distinct_plugins_used_count: number or null`

    Number of distinct plugins used in Cowork sessions. Null while Cowork plugin-use metrics are not enabled for this organization. Approximate (typical error <2%) in date-range mode. Null on aggregated rows where a distinct count cannot be computed.

  - `distinct_session_count: number or null`

    Number of distinct Cowork sessions. Approximate (typical error <2%) in date-range mode. Null on aggregated rows where a distinct count cannot be computed.

  - `distinct_skills_used_count: number or null`

    Number of distinct skills used in Cowork sessions. Approximate (typical error <2%) in date-range mode. Null on aggregated rows where a distinct count cannot be computed.

  - `edit_tool_count: number or null`

    Number of successful Edit tool calls in Cowork sessions. Null while the file-edit metrics are not enabled for this organization.

  - `file_edit_count: number or null`

    Number of successful file-edit tool calls (Edit, MultiEdit, Write, NotebookEdit) in Cowork sessions. Null, never 0, while the file-edit metrics are not enabled for this organization.

  - `message_count: number`

    Number of messages sent in Cowork sessions

  - `multi_edit_tool_count: number or null`

    Number of successful MultiEdit tool calls in Cowork sessions. Null while the file-edit metrics are not enabled for this organization.

  - `notebook_edit_tool_count: number or null`

    Number of successful NotebookEdit tool calls in Cowork sessions. Null while the file-edit metrics are not enabled for this organization.

  - `plugins_used_count: number or null`

    Total number of plugin invocations in Cowork sessions. Null while Cowork plugin-use metrics are not enabled for this organization.

  - `sessions_with_file_edits_count: number or null`

    Number of distinct Cowork sessions with at least one successful file-edit tool call. Null while the file-edit metrics are not enabled for this organization. Approximate (typical error <2%) in date-range mode. Null on aggregated rows where a distinct count cannot be computed.

  - `skills_used_count: number`

    Total number of skill invocations in Cowork sessions

  - `write_tool_count: number or null`

    Number of successful Write tool calls in Cowork sessions. Null while the file-edit metrics are not enabled for this organization.

### Beta Analytics Design Metrics

- `BetaAnalyticsDesignMetrics object`

  Claude Design activity metrics for a single user on a given day.

  - `distinct_projects_created_count: number`

    Number of distinct Claude Design projects created. Exact in date-range mode: a creation belongs to exactly one day, so the per-day counts never overlap and their sum over the window is the exact count of distinct creations in it.

  - `distinct_projects_used_count: number or null`

    Number of distinct Claude Design projects the user worked in. Approximate (typical error <2%) in date-range mode. Null on aggregated rows where a distinct count cannot be computed.

  - `distinct_session_count: number or null`

    Number of distinct Claude Design sessions. Approximate (typical error <2%) in date-range mode. Null on aggregated rows where a distinct count cannot be computed.

  - `message_count: number`

    Number of messages sent in Claude Design sessions

### Beta Analytics Federated Actor

- `BetaAnalyticsFederatedActor object`

  - `type: "federated_actor"`

  - `provider: BetaAnalyticsFederatedActorProvider`

    The trusted provider that asserted the caller's identity.

    - `BetaAnalyticsFederatedActorAWSProvider object`

      - `type: "aws"`

      - `account_id: string`

        The AWS account the organization is bound to.

      - `signed_principal: string`

        The AWS-signed ARN of the IAM principal that made the requests.

    - `BetaAnalyticsFederatedActorAzureProvider object`

      - `type: "azure"`

      - `subscription_id: string`

        The Azure subscription the organization is bound to.

    - `BetaAnalyticsFederatedActorGCPProvider object`

      - `type: "gcp"`

      - `project_number: string`

        The Google Cloud project the organization is bound to.

    - `BetaAnalyticsFederatedActorOIDCProvider object`

      - `type: "oidc"`

      - `issuer: string or null`

        The federation issuer's URL.

  - `subject: string or null`

    The provider's identifier for the caller: on `aws`, the IAM principal ARN (one role is one actor across its sessions); on `gcp`, the caller's IAM principal identifier as Google Cloud reports it, such as `serviceAccount:<email>`, `user:<email>`, or a `principal://...` URI.

### Beta Analytics Federated Actor AWS Provider

- `BetaAnalyticsFederatedActorAWSProvider object`

  - `type: "aws"`

  - `account_id: string`

    The AWS account the organization is bound to.

  - `signed_principal: string`

    The AWS-signed ARN of the IAM principal that made the requests.

### Beta Analytics Federated Actor Azure Provider

- `BetaAnalyticsFederatedActorAzureProvider object`

  - `type: "azure"`

  - `subscription_id: string`

    The Azure subscription the organization is bound to.

### Beta Analytics Federated Actor GCP Provider

- `BetaAnalyticsFederatedActorGCPProvider object`

  - `type: "gcp"`

  - `project_number: string`

    The Google Cloud project the organization is bound to.

### Beta Analytics Federated Actor OIDC Provider

- `BetaAnalyticsFederatedActorOIDCProvider object`

  - `type: "oidc"`

  - `issuer: string or null`

    The federation issuer's URL.

### Beta Analytics Federated Actor Provider

- `BetaAnalyticsFederatedActorProvider = BetaAnalyticsFederatedActorAWSProvider or BetaAnalyticsFederatedActorAzureProvider or BetaAnalyticsFederatedActorGCPProvider or BetaAnalyticsFederatedActorOIDCProvider`

  - `BetaAnalyticsFederatedActorAWSProvider object`

    - `type: "aws"`

    - `account_id: string`

      The AWS account the organization is bound to.

    - `signed_principal: string`

      The AWS-signed ARN of the IAM principal that made the requests.

  - `BetaAnalyticsFederatedActorAzureProvider object`

    - `type: "azure"`

    - `subscription_id: string`

      The Azure subscription the organization is bound to.

  - `BetaAnalyticsFederatedActorGCPProvider object`

    - `type: "gcp"`

    - `project_number: string`

      The Google Cloud project the organization is bound to.

  - `BetaAnalyticsFederatedActorOIDCProvider object`

    - `type: "oidc"`

    - `issuer: string or null`

      The federation issuer's URL.

### Beta Analytics Grouped Cost Type

- `BetaAnalyticsGroupedCostType = "code_execution" or "session_usage" or "tokens" or "web_search"`

  - `"code_execution"`

  - `"session_usage"`

  - `"tokens"`

  - `"web_search"`

### Beta Analytics Inference Geo Filter

- `BetaAnalyticsInferenceGeoFilter = "global" or "not_available" or "us"`

  - `"global"`

  - `"not_available"`

  - `"us"`

### Beta Analytics Lines Of Code

- `BetaAnalyticsLinesOfCode object`

  Lines of code added and removed via Claude Code.

  - `added_count: number`

    Lines of code added

  - `removed_count: number`

    Lines of code removed

### Beta Analytics Office Metrics

- `BetaAnalyticsOfficeMetrics object`

  Office Agent activity metrics for a single user on a given day, broken out by Office product.

  - `excel: BetaAnalyticsOfficeProductMetrics`

    Office Agent activity metrics for a single user on a given day within one Office product.

    - `connectors_used_count: number`

      Number of MCP connector invocations

    - `distinct_connectors_used_count: number or null`

      Number of distinct MCP connectors used. Approximate (typical error <2%) in date-range mode. Null on aggregated rows where a distinct count cannot be computed.

    - `distinct_session_count: number or null`

      Number of distinct Office Agent sessions. Approximate (typical error <2%) in date-range mode. Null on aggregated rows where a distinct count cannot be computed.

    - `distinct_skills_used_count: number or null`

      Number of distinct skills used. Approximate (typical error <2%) in date-range mode. Null on aggregated rows where a distinct count cannot be computed.

    - `message_count: number`

      Number of messages sent

    - `skills_used_count: number`

      Number of skill invocations

  - `outlook: BetaAnalyticsOfficeProductMetrics`

    Office Agent activity metrics for a single user on a given day within one Office product.

  - `powerpoint: BetaAnalyticsOfficeProductMetrics`

    Office Agent activity metrics for a single user on a given day within one Office product.

  - `word: BetaAnalyticsOfficeProductMetrics`

    Office Agent activity metrics for a single user on a given day within one Office product.

### Beta Analytics Office Product Metrics

- `BetaAnalyticsOfficeProductMetrics object`

  Office Agent activity metrics for a single user on a given day within one Office product.

  - `connectors_used_count: number`

    Number of MCP connector invocations

  - `distinct_connectors_used_count: number or null`

    Number of distinct MCP connectors used. Approximate (typical error <2%) in date-range mode. Null on aggregated rows where a distinct count cannot be computed.

  - `distinct_session_count: number or null`

    Number of distinct Office Agent sessions. Approximate (typical error <2%) in date-range mode. Null on aggregated rows where a distinct count cannot be computed.

  - `distinct_skills_used_count: number or null`

    Number of distinct skills used. Approximate (typical error <2%) in date-range mode. Null on aggregated rows where a distinct count cannot be computed.

  - `message_count: number`

    Number of messages sent

  - `skills_used_count: number`

    Number of skill invocations

### Beta Analytics Order

- `BetaAnalyticsOrder = "asc" or "desc"`

  Sort direction: `asc` or `desc`. Defaults to `asc` for the endpoint's sort column and to `desc` when `order_by` names a metric (a top-N ranking). Applies to `order_by`, or to the endpoint's default sort field when `order_by` is omitted.

  - `"asc"`

  - `"desc"`

### Beta Analytics Plugin Activity

- `BetaAnalyticsPluginActivity object`

  Per-plugin install + invocation activity for a given day.

  With `group_by[]=user_id` / `rbac_group_id` / `product` (`cowork`,
  `claude_code` and `chat_cowork_unified` only on this endpoint) each row is
  one (plugin, user), (plugin, group), or (plugin, product) cut: the flat
  `user_id` / `rbac_group_id` / `product` keys carry the cut and the counts
  are scoped to it.

  - `claude_code_metrics: BetaAnalyticsPluginClaudeCodeMetrics`

    Claude Code activity metrics for a single plugin on a given day.

    - `distinct_session_plugin_used_count: number or null`

      Number of distinct Claude Code sessions in which the plugin was invoked. Null on aggregated rows where a distinct count cannot be computed.

  - `cowork_metrics: BetaAnalyticsPluginCoworkMetrics`

    Cowork activity metrics for a single plugin on a given day.

    - `distinct_session_plugin_used_count: number or null`

      Number of distinct Cowork sessions in which the plugin was invoked. Null on aggregated rows where a distinct count cannot be computed.

  - `distinct_user_count: number`

    Number of distinct users with recorded install or invocation activity for the plugin on the requested day (install-only users count), or, in date-range mode, over the requested window — recomputed as an exact distinct count over the window, never a sum of per-day values.

  - `install_count: number or null`

    Number of distinct users who installed the plugin on the requested day, or, in date-range mode, over the requested window — recomputed as an exact distinct count over the window, never a sum of per-day values.

  - `invocation_count: number`

    Number of plugin invocations on the requested day

  - `organization_plugin_id: string or null`

    ID of the organization's own plugin that matches this row, or null if there's no match or the ID is unknown. The Plugins API uses the same ID. Usage reported for this ID may include other plugins with the same name. A future API version will move this ID to `plugin_id`.

  - `plugin_id: string or null`

    Same as `qualified_plugin_name`. A future API version will return the plugin's ID here instead.

  - `plugin_name: string`

    Name of the plugin

  - `qualified_plugin_name: string or null`

    Plugin and marketplace name (e.g. `serena@claude-plugins-official`). Null if it isn't known.

  - `chat_cowork_unified_metrics: optional BetaAnalyticsPluginChatCoworkUnifiedMetrics or null`

    Plugin use recorded while members had Chat and Cowork unified (Cowork's features inside claude.ai chat) turned on. A count is null in date-range mode where it cannot be computed. Omitted from the response where Chat and Cowork unified is not available.

    - `distinct_session_plugin_used_count: number or null`

      Same measure as `cowork_metrics.distinct_session_plugin_used_count`, for activity recorded while members had Chat and Cowork unified turned on. Null on aggregated rows where a distinct count cannot be computed.

  - `product: optional string or null`

    Product that produced this row's activity: one of `chat`, `claude_code`, `cowork`, `office_agent`, or `chat_cowork_unified` (Chat and Cowork unified). These are the canonical Cost & Usage product names; an `office_agent` row's per-surface breakdown is in its `office_metrics`. On `/plugins` only `cowork`, `claude_code` and `chat_cowork_unified` occur (the only surfaces with plugin attribution); on `/artifacts` only `chat`, `claude_code`, `cowork` and `chat_cowork_unified` occur (the surfaces that create artifacts); `/apps/chat/projects` does not support the product dimension (a `product` entry in `group_by[]` or `filter[]` there is rejected). Present only when the request grouped by `product`.

  - `rbac_group_id: optional string or null`

    Tagged RBAC group identifier (`rbac_group_...`), matching the spend-limits API spelling. Present only when the request grouped by `rbac_group_id`.

  - `rbac_group_name: optional string or null`

    Resolved RBAC group display name, alongside `rbac_group_id` when name resolution is available. Null if the group has been deleted or its name could not be resolved; `rbac_group_id` remains the stable key.

  - `user_id: optional string or null`

    Tagged user identifier (e.g. `user_...`). Present only when the request grouped by `user_id`.

### Beta Analytics Plugin Chat Cowork Unified Metrics

- `BetaAnalyticsPluginChatCoworkUnifiedMetrics object`

  A plugin's use in Cowork sessions recorded while members had Chat
  and Cowork unified turned on.

  - `distinct_session_plugin_used_count: number or null`

    Same measure as `cowork_metrics.distinct_session_plugin_used_count`, for activity recorded while members had Chat and Cowork unified turned on. Null on aggregated rows where a distinct count cannot be computed.

### Beta Analytics Plugin Claude Code Metrics

- `BetaAnalyticsPluginClaudeCodeMetrics object`

  Claude Code activity metrics for a single plugin on a given day.

  - `distinct_session_plugin_used_count: number or null`

    Number of distinct Claude Code sessions in which the plugin was invoked. Null on aggregated rows where a distinct count cannot be computed.

### Beta Analytics Plugin Cowork Metrics

- `BetaAnalyticsPluginCoworkMetrics object`

  Cowork activity metrics for a single plugin on a given day.

  - `distinct_session_plugin_used_count: number or null`

    Number of distinct Cowork sessions in which the plugin was invoked. Null on aggregated rows where a distinct count cannot be computed.

### Beta Analytics Plugin Group By

- `BetaAnalyticsPluginGroupBy = "product" or "rbac_group_id" or "user_id"`

  A dimension to group plugin activity by.

  - `"product"`

  - `"rbac_group_id"`

  - `"user_id"`

### Beta Analytics Product Filter

- `BetaAnalyticsProductFilter = "chat" or "chat_cowork_unified" or "claude-tag" or 7 more`

  Publicly documented product surfaces. `claude-tag` is Claude Tag, the Claude product in Slack. `chat_cowork_unified` is Chat and Cowork unified, Cowork's features inside claude.ai chat: chat and Cowork usage by a member who has it turned on is reported under this value instead of `chat` or `cowork`. It is accepted as a filter only where Chat and Cowork unified is available. `claude_meetings` is work that Claude Meetings runs for the organization rather than for a user account. Some of that work is reported under `claude_code` instead, including work from before the organization's reports began to show `claude_meetings`. Other Claude Meetings usage, such as Claude using a member's connectors in a meeting, is reported as a member's own usage and not under `claude_meetings`. `science` is Claude Science. Use of the Claude Science plugin in chat and Cowork can be reported under `chat`, `cowork`, or `chat_cowork_unified` instead.

  - `"chat"`

  - `"chat_cowork_unified"`

  - `"claude-tag"`

  - `"claude_code"`

  - `"claude_design"`

  - `"claude_in_chrome"`

  - `"claude_meetings"`

  - `"cowork"`

  - `"office_agent"`

  - `"science"`

### Beta Analytics Project Activity

- `BetaAnalyticsProjectActivity object`

  Per-project activity data for a given day.

  - `created_at: string or null`

    Project creation timestamp in RFC 3339 format. Null if the project was deleted before attribution was recorded.

    format: date-time

  - `created_by: BetaAnalyticsUser or null`

    User who created the project. Null if the project was deleted before attribution was recorded, or if the creator's account no longer exists.

    - `type: "user"`

      Object type. Always `user`.

      default: user

    - `id: string`

      Tagged user identifier (e.g. `user_...`)

    - `email_address: string`

      Email address of the user

  - `distinct_conversation_count: number or null`

    Number of distinct conversations in the project. Null on aggregated rows where a distinct count cannot be computed.

  - `distinct_user_count: number`

    Number of distinct users who used the project on the requested day, or, in date-range mode, over the requested window — recomputed as an exact distinct count over the window, never a sum of per-day values.

  - `message_count: number`

    Number of messages sent in the project on the requested day

  - `project_id: string`

    Tagged project identifier (e.g. `claude_proj_...`)

  - `project_name: string`

    Name of the project

  - `rbac_group_id: optional string or null`

    Tagged RBAC group identifier (`rbac_group_...`), matching the spend-limits API spelling. Present only when the request grouped by `rbac_group_id`.

  - `rbac_group_name: optional string or null`

    Resolved RBAC group display name, alongside `rbac_group_id` when name resolution is available. Null if the group has been deleted or its name could not be resolved; `rbac_group_id` remains the stable key.

  - `user_id: optional string or null`

    Tagged user identifier (e.g. `user_...`). Present only when the request grouped by `user_id`.

### Beta Analytics Project Creator Actor

- `BetaAnalyticsProjectCreatorActor object`

  The user who created the project, identified by user ID and email
  address.

  - `type: "user_actor"`

    Actor type. Always `user_actor`.

    default: user_actor

  - `email_address: string`

    Email address of the user

  - `user_id: string`

    Tagged user identifier (e.g. `user_...`)

### Beta Analytics Project Group By

- `BetaAnalyticsProjectGroupBy = "rbac_group_id" or "user_id"`

  A dimension to group chat project activity by.

  - `"rbac_group_id"`

  - `"user_id"`

### Beta Analytics Report User Actor

- `BetaAnalyticsReportUserActor object`

  - `type: "user_actor"`

    Actor type. Always `"user_actor"`.

  - `deleted: boolean`

    True when the account has been deleted, or when the user is no longer a member of the organization or its associated organizations (for example, their membership was removed or they were deprovisioned via your identity provider). `email_address` and `name` follow the rules described on those fields. The `user_id` is still populated for reconciliation.

  - `email_address: string or null`

    The user's current email address, including for most users who are no longer members of the organization. Null when the account has been deleted and for system-minted service accounts. Can also be withheld (null) for a user who is no longer a member.

  - `name: string or null`

    The user's current full name. `"Deleted User"` when the account has been deleted, or when the user is no longer a member and the organization hides removed users' names. Otherwise null when the user has not set one, or when `email_address` is withheld.

  - `user_id: string`

    Tagged user ID.

### Beta Analytics Science Metrics

- `BetaAnalyticsScienceMetrics object`

  Claude Science activity metrics for a single user on a given day.

  - `delegation_count: number`

    Number of delegations (handoffs to a specialized agent) in Claude Science sessions

  - `distinct_session_count: number or null`

    Number of distinct Claude Science sessions. Approximate (typical error <2%) in date-range mode. Null on aggregated rows where a distinct count cannot be computed.

  - `message_count: number`

    Number of messages sent in Claude Science sessions

  - `remote_compute_job_count: number`

    Number of remote compute jobs launched from Claude Science sessions

  - `skills_used_count: number`

    Total number of skill invocations in Claude Science sessions

### Beta Analytics Server Tool Use

- `BetaAnalyticsServerToolUse object`

  - `web_search_requests: number`

    The number of web search requests made.

### Beta Analytics Service Account Actor

- `BetaAnalyticsServiceAccountActor object`

  - `type: "service_account_actor"`

  - `service_account_id: string`

    Tagged service account ID.

### Beta Analytics Service Tier

- `BetaAnalyticsServiceTier = "batch" or "flex" or "flex_discount" or 3 more`

  - `"batch"`

  - `"flex"`

  - `"flex_discount"`

  - `"priority"`

  - `"priority_on_demand"`

  - `"standard"`

### Beta Analytics Session Project Activity

- `BetaAnalyticsSessionProjectActivity object`

  Per-project activity data for a given day, for projects in the new
  projects experience.

  - `attributed_list_price: string or null`

    List-price (rate-card) value of the requests sessions made in this project, as a decimal string in the minor unit of `currency`. Undiscounted, and it does not tie to billed spend. Null under the same conditions as `estimated_overage_spend`.

  - `created_at: string or null`

    Project creation timestamp in RFC 3339 format. Null if no creation was recorded.

    format: date-time

  - `created_by: BetaAnalyticsProjectCreatorActor or null`

    User who created the project. Null if no creation was recorded, or if the creator's account no longer exists.

    - `type: "user_actor"`

      Actor type. Always `user_actor`.

      default: user_actor

    - `email_address: string`

      Email address of the user

    - `user_id: string`

      Tagged user identifier (e.g. `user_...`)

  - `currency: string or null`

    Currency for this row's monetary fields (`estimated_overage_spend` and `attributed_list_price`), as an uppercase ISO-4217 code. Always "USD" when either amount is populated; null whenever both amounts are null.

  - `distinct_session_count: number or null`

    Number of sessions (the project chat or a thread) that made at least one request to Claude. A failed or cancelled request counts only if its list price is above zero. Null on aggregated rows where a distinct count cannot be computed.

  - `distinct_user_count: number`

    Number of distinct users with activity in the project on the requested day, or, in date-range mode, over the requested window — recomputed as an exact distinct count over the window, never a sum of per-day values. A user has activity if they sent a message, or if a session or routine they started made a request to Claude. A failed or cancelled request counts only if its list price is above zero.

  - `estimated_overage_spend: string or null`

    Estimated overage spend attributed to this project, as a decimal string in the minor unit of `currency` (cents for USD): an allocation of each member's daily post-discount, pre-credit metered overage spend on each product these sessions billed under, across that member's projects, in proportion to the list price of the requests their sessions made in each. Usage outside a project is not represented. An estimate, not a billing number. Null when spend reporting is not enabled for this organization or spend data is temporarily unavailable. Date-range rollup mode returns the window's sum.

  - `message_count: number`

    Number of messages users sent in the project on the requested day

  - `project_id: string`

    Tagged project identifier (e.g. `chan_...`)

  - `project_name: string or null`

    Name a member gave the project. Null when there is no name to show: the project has no name, is private, is deleted, or cannot be resolved.

  - `project_status: BetaAnalyticsSessionProjectStatus or null`

    State of the project now, not on the requested day. `active` or `archived`, or null when the project is deleted or cannot be resolved. More values may be added.

    - `"active"`

    - `"archived"`

  - `product: optional string or null`

    Product the project's usage bills under for its whole life, set when the project is created: `claude_code` or `chat_cowork_unified` (Chat and Cowork unified). Omitted when the product is not known. More values may be added. Not a `group_by[]` or `filter[]` dimension here.

  - `rbac_group_id: optional string or null`

    Tagged RBAC group identifier (`rbac_group_...`), matching the spend-limits API spelling. Present only when the request grouped by `rbac_group_id`.

  - `rbac_group_name: optional string or null`

    Resolved RBAC group display name, alongside `rbac_group_id` when name resolution is available. Null if the group has been deleted or its name could not be resolved; `rbac_group_id` remains the stable key.

  - `user_id: optional string or null`

    Tagged user identifier (e.g. `user_...`). Present only when the request grouped by `user_id`.

### Beta Analytics Session Project Group By

- `BetaAnalyticsSessionProjectGroupBy = "rbac_group_id" or "user_id"`

  A dimension to group project activity by.

  - `"rbac_group_id"`

  - `"user_id"`

### Beta Analytics Session Project Status

- `BetaAnalyticsSessionProjectStatus = "active" or "archived"`

  - `"active"`

  - `"archived"`

### Beta Analytics Single Day Activity Summary

- `BetaAnalyticsSingleDayActivitySummary object`

  Per-day entry in the /summaries response.

  - `assigned_seat_count: number or null`

    Number of seats currently assigned to members. Null when the response is scoped to an RBAC group — seat assignment is org-wide and has no per-group analogue.

  - `cowork_daily_active_user_count: number`

    Number of users with Cowork activity on the requested day

  - `cowork_monthly_active_user_count: number`

    Number of users with Cowork activity in the 30-day rolling window

  - `cowork_weekly_active_user_count: number`

    Number of users with Cowork activity in the 7-day rolling window

  - `daily_active_user_count: number`

    Number of users with token consumption on the requested day

  - `daily_adoption_rate: number or null`

    Percentage of assigned seats with activity on the requested day (`DAU / assigned_seat_count * 100`). Null when the response is scoped to an RBAC group.

  - `ending_at: string`

    End of the aggregation period (exclusive), UTC midnight in RFC 3339 format (e.g. `2026-01-16T00:00:00Z`).

    format: date-time

  - `monthly_active_user_count: number`

    Number of users with token consumption in the 30-day rolling window

  - `monthly_adoption_rate: number or null`

    Percentage of assigned seats with activity in the 30-day rolling window (`MAU / assigned_seat_count * 100`). Null when the response is scoped to an RBAC group.

  - `pending_invite_count: number or null`

    Number of pending invitations to join the organization. Null when the response is scoped to an RBAC group.

  - `starting_at: string`

    Start of the aggregation period (inclusive), UTC midnight in RFC 3339 format (e.g. `2026-01-15T00:00:00Z`).

    format: date-time

  - `weekly_active_user_count: number`

    Number of users with token consumption in the 7-day rolling window

  - `weekly_adoption_rate: number or null`

    Percentage of assigned seats with activity in the 7-day rolling window (`WAU / assigned_seat_count * 100`). Null when the response is scoped to an RBAC group.

  - `chat_cowork_unified_daily_active_user_count: optional number or null`

    Number of users with activity in Chat and Cowork unified on the requested day. Omitted from the response where Chat and Cowork unified is not available.

  - `chat_cowork_unified_monthly_active_user_count: optional number or null`

    Number of users with activity in Chat and Cowork unified in the 28-day rolling window (30 days when the request filters by `rbac_group_id`). Omitted from the response where Chat and Cowork unified is not available.

  - `chat_cowork_unified_weekly_active_user_count: optional number or null`

    Number of users with activity in Chat and Cowork unified in the 7-day rolling window. Omitted from the response where Chat and Cowork unified is not available.

  - `chat_daily_active_user_count: optional number or null`

    Number of users with claude.ai (chat) activity on the requested day. Omitted from the response while the per-product breakdown is not enabled for this organization.

  - `chat_monthly_active_user_count: optional number or null`

    Number of users with claude.ai (chat) activity in the 30-day rolling window. Omitted from the response while the per-product breakdown is not enabled for this organization.

  - `chat_weekly_active_user_count: optional number or null`

    Number of users with claude.ai (chat) activity in the 7-day rolling window. Omitted from the response while the per-product breakdown is not enabled for this organization.

  - `claude_code_daily_active_user_count: optional number or null`

    Number of users with Claude Code activity on the requested day. Omitted from the response while the per-product breakdown is not enabled for this organization.

  - `claude_code_monthly_active_user_count: optional number or null`

    Number of users with Claude Code activity in the 30-day rolling window. Omitted from the response while the per-product breakdown is not enabled for this organization.

  - `claude_code_weekly_active_user_count: optional number or null`

    Number of users with Claude Code activity in the 7-day rolling window. Omitted from the response while the per-product breakdown is not enabled for this organization.

  - `claude_design_daily_active_user_count: optional number or null`

    Number of users with Claude Design activity on the requested day. Omitted from the response while the per-product breakdown is not enabled for this organization.

  - `claude_design_monthly_active_user_count: optional number or null`

    Number of users with Claude Design activity in the 30-day rolling window. Omitted from the response while the per-product breakdown is not enabled for this organization.

  - `claude_design_weekly_active_user_count: optional number or null`

    Number of users with Claude Design activity in the 7-day rolling window. Omitted from the response while the per-product breakdown is not enabled for this organization.

  - `claude_tag_daily_active_user_count: optional number or null`

    Number of Slack users active in Claude Tag on the requested day. Counts distinct Slack users, including users who have not linked a Claude account, so it can exceed `daily_active_user_count` and `assigned_seat_count`. Null on a day with no measured value, when Claude Tag data cannot be read for the request, and when the response is scoped to an RBAC group, because an unlinked user belongs to no group. Omitted from the response on deployments that do not offer Claude Tag reporting.

  - `claude_tag_monthly_active_user_count: optional number or null`

    Number of Slack users active in Claude Tag in the 28-day rolling window. Counts distinct Slack users, including users who have not linked a Claude account, so it can exceed `daily_active_user_count` and `assigned_seat_count`. Null on a day with no measured value, when Claude Tag data cannot be read for the request, and when the response is scoped to an RBAC group, because an unlinked user belongs to no group. Omitted from the response on deployments that do not offer Claude Tag reporting.

  - `claude_tag_weekly_active_user_count: optional number or null`

    Number of Slack users active in Claude Tag in the 7-day rolling window. Counts distinct Slack users, including users who have not linked a Claude account, so it can exceed `daily_active_user_count` and `assigned_seat_count`. Null on a day with no measured value, when Claude Tag data cannot be read for the request, and when the response is scoped to an RBAC group, because an unlinked user belongs to no group. Omitted from the response on deployments that do not offer Claude Tag reporting.

  - `office_agent_daily_active_user_count: optional number or null`

    Number of users with Claude in Office activity on the requested day. Omitted from the response while the per-product breakdown is not enabled for this organization.

  - `office_agent_monthly_active_user_count: optional number or null`

    Number of users with Claude in Office activity in the 30-day rolling window. Omitted from the response while the per-product breakdown is not enabled for this organization.

  - `office_agent_weekly_active_user_count: optional number or null`

    Number of users with Claude in Office activity in the 7-day rolling window. Omitted from the response while the per-product breakdown is not enabled for this organization.

  - `science_daily_active_user_count: optional number or null`

    Number of users with Claude Science activity on the requested day. Omitted from the response while the per-product breakdown is not enabled for this organization.

  - `science_entitled_user_count: optional number or null`

    Number of users with a Claude Science seat entitlement (per-seat RBAC) at the time of the daily snapshot. The funnel top; independent of the org-level Claude Science toggle. Null when the response is scoped to an RBAC group — entitlement is org-wide and has no per-group analogue. Omitted from the response while the per-product breakdown is not enabled for this organization.

  - `science_monthly_active_user_count: optional number or null`

    Number of users with Claude Science activity in the 30-day rolling window. Omitted from the response while the per-product breakdown is not enabled for this organization.

  - `science_weekly_active_user_count: optional number or null`

    Number of users with Claude Science activity in the 7-day rolling window. Omitted from the response while the per-product breakdown is not enabled for this organization.

### Beta Analytics Skill Activity

- `BetaAnalyticsSkillActivity object`

  Per-skill activity data for a given day.

  - `attributed_list_price: string or null`

    List-price (rate-card) value of the member requests attributed to this skill, as a decimal string in the minor unit of `currency` (cents for USD), from Claude Code, Cowork, and Office Agent request-level attribution — the value of requests that involved the skill, not the skill's incremental cost. Unlike `estimated_overage_spend` this reflects usage value regardless of how it was funded — seat-covered usage counts — but it is undiscounted and does not tie to billed spend or the organization's spend reporting. claude.ai chat usage carries no request-level attribution and contributes nothing: the field is null on `chat` product rows and on `office_agent` product cuts dated before 2026-06-18 (the Office Agent attribution data-start), and on ungrouped rows it covers the Claude Code + Cowork + Office Agent share only (null when no attributable usage exists). Also null under the same conditions as `estimated_overage_spend` (spend reporting not enabled for this organization, `office_agent` product cuts before the 2026-06-18 data-start). "0" means attributable usage existed but none was attributed to this skill. Addable across days: date-range rollup mode returns the window's sum. On `group_by[]` and `filter[]` shapes both amounts can total below the ungrouped value for the same skill over the same date or range: spend attributed to a member–skill pair with no counted usage on that day is excluded from those cuts.

  - `chat_metrics: BetaAnalyticsSkillChatMetrics`

    Claude.ai activity metrics for a single skill on a given day.

    - `distinct_conversation_skill_used_count: number or null`

      Number of distinct conversations in which the skill was used. A skill counts as used only when it is explicitly activated — the model (or the user, via the skill's slash command) invokes it, reading its instructions into context as part of that activation. Skills that are merely installed or listed as available, or whose content reaches the context without an activation (preloaded, hook-injected, or read as a plain file), are not counted. Approximate (typical error <2%) in date-range mode. Null on aggregated rows where a distinct count cannot be computed.

  - `claude_code_metrics: BetaAnalyticsSkillClaudeCodeMetrics`

    Claude Code activity metrics for a single skill on a given day.

    - `distinct_session_skill_used_count: number or null`

      Number of distinct Claude Code sessions in which the skill was used. A skill counts as used only when it is explicitly activated — the model (or the user, via the skill's slash command) invokes it, reading its instructions into context as part of that activation. Skills that are merely installed or listed as available, or whose content reaches the context without an activation (preloaded, hook-injected, or read as a plain file), are not counted. Approximate (typical error <2%) in date-range mode. Null on aggregated rows where a distinct count cannot be computed.

  - `cowork_metrics: BetaAnalyticsSkillCoworkMetrics`

    Cowork activity metrics for a single skill on a given day.

    - `distinct_session_skill_used_count: number or null`

      Number of distinct Cowork sessions in which the skill was used. A skill counts as used only when it is explicitly activated — the model (or the user, via the skill's slash command) invokes it, reading its instructions into context as part of that activation. Skills that are merely installed or listed as available, or whose content reaches the context without an activation (preloaded, hook-injected, or read as a plain file), are not counted. Approximate (typical error <2%) in date-range mode. Null on aggregated rows where a distinct count cannot be computed.

  - `currency: string or null`

    Currency for this row's monetary fields (`estimated_overage_spend` and `attributed_list_price`), as an uppercase ISO-4217 code. Always "USD" when either amount is populated; null whenever both amounts are null.

  - `distinct_user_count: number`

    Number of distinct users who used the skill on the requested day, or, in date-range mode, over the requested window — recomputed as an exact distinct count over the window, never a sum of per-day values. A skill counts as used only when it is explicitly activated — the model (or the user, via the skill's slash command) invokes it, reading its instructions into context as part of that activation. Skills that are merely installed or listed as available, or whose content reaches the context without an activation (preloaded, hook-injected, or read as a plain file), are not counted.

  - `enable_count: number or null`

    Distinct accounts that enabled this skill on the requested day (claude.ai only — the skill analog of plugin `install_count`). The count is org-wide: null when enable reporting is not enabled for this organization, or when the request scopes to `user_id` / `rbac_group_id` / `product` via `group_by[]` or `filter[]` (an org-wide count would be misleading on per-cut rows). A distinct count, not an event count: summing across days double-counts members who enable the skill on more than one day, so it is also null in date-range rollup mode (`starting_date`/`ending_date`).

  - `estimated_overage_spend: string or null`

    Estimated overage spend attributed to this skill, as a decimal string in the minor unit of `currency` (cents for USD; "1250" is $12.50, fractional cents possible) — an allocation of each member's daily post-discount, pre-credit metered overage spend (the same cost basis as the organization's spend reporting and the Cost & Usage API, so per-skill figures are directly comparable; spend with no skill attribution — including any member-day without skill invocations — is not represented, so skill rows sum to at most those totals) across the skills the member used. Overage only: usage covered by included seat allowances bills nothing and allocates $0 here — see `attributed_list_price` for the funding-independent usage-value companion. Claude Code, Cowork, and Office Agent spend use request-level skill attribution; claude.ai chat spend is approximated proportionally to skill-invoking messages. An estimate, not a billing number — and the cost of the requests/messages that involved the skill, not the skill's incremental cost (the same request would still have cost something without the skill active). "0" means no overage spend was attributed; null when spend reporting is not enabled for this organization, on `office_agent` product cuts dated before 2026-06-18 (the Office Agent attribution data-start). Addable across days: date-range rollup mode (`starting_date`/`ending_date`) returns the window's sum. With `group_by[]=user_id` each row carries the user's own attributed spend. On `group_by[]` and `filter[]` shapes both amounts can total below the ungrouped value for the same skill over the same date or range: spend attributed to a member–skill pair with no counted usage on that day is excluded from those cuts.

  - `invocation_count: number or null`

    Total number of times this skill was invoked on the requested day (the skill analog of plugin `invocation_count`). Unlike `distinct_user_count` — which answers '\# of users' — this is the true '# of uses'. A skill counts as used only when it is explicitly activated — the model (or the user, via the skill's slash command) invokes it, reading its instructions into context as part of that activation. Skills that are merely installed or listed as available, or whose content reaches the context without an activation (preloaded, hook-injected, or read as a plain file), are not counted. Null when invocation reporting is not enabled for this organization. Sum across a date range for total uses in the window — date-range rollup mode (`starting_date`/`ending_date`) returns this sum directly.

  - `office_metrics: BetaAnalyticsSkillOfficeMetrics`

    Office Agent activity metrics for a single skill on a given day, broken out by Office product.

    - `excel: BetaAnalyticsSkillOfficeProductMetrics`

      Office Agent activity metrics for a single skill on a given day within one Office product.

      - `distinct_session_skill_used_count: number or null`

        Number of distinct Office Agent sessions in which the skill was used. A skill counts as used only when it is explicitly activated — the model (or the user, via the skill's slash command) invokes it, reading its instructions into context as part of that activation. Skills that are merely installed or listed as available, or whose content reaches the context without an activation (preloaded, hook-injected, or read as a plain file), are not counted. Approximate (typical error <2%) in date-range mode. Null on aggregated rows where a distinct count cannot be computed.

    - `outlook: BetaAnalyticsSkillOfficeProductMetrics`

      Office Agent activity metrics for a single skill on a given day within one Office product.

    - `powerpoint: BetaAnalyticsSkillOfficeProductMetrics`

      Office Agent activity metrics for a single skill on a given day within one Office product.

    - `word: BetaAnalyticsSkillOfficeProductMetrics`

      Office Agent activity metrics for a single skill on a given day within one Office product.

  - `plugin_id: string or null`

    ID of the plugin that the skill came from, as the Plugins API returns it. Null if that isn't known, and for Anthropic's plugins.

  - `share_status: "organization" or "private" or "public" or null`

    Skill share status (claude.ai only): one of `private`, `organization`, or `public`. Null for skills used only in Claude Code or Office (no per-skill share-status concept) and when share-status reporting is not yet available for the organization. Filterable via `filter[]=share_status:{value}`.

    - `"organization"`

    - `"private"`

    - `"public"`

  - `skill_display_name: string or null`

    Human-readable display name for rows whose `skill_name` is an opaque skill id (user/organization skill types and plugin-delivered skills, whose user-defined names usage reports generally withhold). Organization-shared skills and skills delivered by the organization's own plugins (its plugin marketplaces and its library) resolve; plugin skill names are shown without their 'plugin:' prefix. The literal 'unknown' bucket row gets a fixed 'Unknown skill' label. For a member's own skill (private or personal-plugin) it is null, except when the skill's owner used it from Claude Code or Cowork in the requested period: then it shows the name that client reported at the time. Apart from that, the names of members' own skills are not disclosed to analytics-key holders. Also null for Anthropic-provided plugin skills (not resolved), for an organization skill or plugin whose name can no longer be found (for example, one since deleted), when `skill_name` is already a display name, or when display-name resolution is not enabled for this organization.

  - `skill_name: string`

    Name of the skill

  - `chat_cowork_unified_metrics: optional BetaAnalyticsSkillChatCoworkUnifiedMetrics or null`

    Skill use recorded while members had Chat and Cowork unified (Cowork's features inside claude.ai chat) turned on, split into chat conversations and Cowork sessions. A count is null in date-range mode where it cannot be computed. Omitted from the response where Chat and Cowork unified is not available.

    - `chat: BetaAnalyticsSkillChatCoworkUnifiedChatMetrics`

      A skill's use in chat conversations recorded while members had
      Chat and Cowork unified turned on.

      - `distinct_conversation_skill_used_count: number or null`

        Same measure as `chat_metrics.distinct_conversation_skill_used_count`, for activity recorded while members had Chat and Cowork unified turned on. Approximate (typical error <2%) in date-range mode. Null on aggregated rows where a distinct count cannot be computed.

    - `sessions: BetaAnalyticsSkillChatCoworkUnifiedSessionsMetrics`

      A skill's use in Cowork sessions recorded while members had Chat
      and Cowork unified turned on.

      - `distinct_session_skill_used_count: number or null`

        Same measure as `cowork_metrics.distinct_session_skill_used_count`, for activity recorded while members had Chat and Cowork unified turned on. Approximate (typical error <2%) in date-range mode. Null on aggregated rows where a distinct count cannot be computed.

  - `product: optional string or null`

    Product that produced this row's activity: one of `chat`, `claude_code`, `cowork`, `office_agent`, or `chat_cowork_unified` (Chat and Cowork unified). These are the canonical Cost & Usage product names; an `office_agent` row's per-surface breakdown is in its `office_metrics`. On `/plugins` only `cowork`, `claude_code` and `chat_cowork_unified` occur (the only surfaces with plugin attribution); on `/artifacts` only `chat`, `claude_code`, `cowork` and `chat_cowork_unified` occur (the surfaces that create artifacts); `/apps/chat/projects` does not support the product dimension (a `product` entry in `group_by[]` or `filter[]` there is rejected). Present only when the request grouped by `product`.

  - `rbac_group_id: optional string or null`

    Tagged RBAC group identifier (`rbac_group_...`), matching the spend-limits API spelling. Present only when the request grouped by `rbac_group_id`.

  - `rbac_group_name: optional string or null`

    Resolved RBAC group display name, alongside `rbac_group_id` when name resolution is available. Null if the group has been deleted or its name could not be resolved; `rbac_group_id` remains the stable key.

  - `user_id: optional string or null`

    Tagged user identifier (e.g. `user_...`). Present only when the request grouped by `user_id`.

### Beta Analytics Skill Chat Cowork Unified Chat Metrics

- `BetaAnalyticsSkillChatCoworkUnifiedChatMetrics object`

  A skill's use in chat conversations recorded while members had
  Chat and Cowork unified turned on.

  - `distinct_conversation_skill_used_count: number or null`

    Same measure as `chat_metrics.distinct_conversation_skill_used_count`, for activity recorded while members had Chat and Cowork unified turned on. Approximate (typical error <2%) in date-range mode. Null on aggregated rows where a distinct count cannot be computed.

### Beta Analytics Skill Chat Cowork Unified Metrics

- `BetaAnalyticsSkillChatCoworkUnifiedMetrics object`

  A skill's use in Chat and Cowork unified on one day: `chat` holds its use
  in chat conversations and `sessions` its use in Cowork sessions.

  - `chat: BetaAnalyticsSkillChatCoworkUnifiedChatMetrics`

    A skill's use in chat conversations recorded while members had
    Chat and Cowork unified turned on.

    - `distinct_conversation_skill_used_count: number or null`

      Same measure as `chat_metrics.distinct_conversation_skill_used_count`, for activity recorded while members had Chat and Cowork unified turned on. Approximate (typical error <2%) in date-range mode. Null on aggregated rows where a distinct count cannot be computed.

  - `sessions: BetaAnalyticsSkillChatCoworkUnifiedSessionsMetrics`

    A skill's use in Cowork sessions recorded while members had Chat
    and Cowork unified turned on.

    - `distinct_session_skill_used_count: number or null`

      Same measure as `cowork_metrics.distinct_session_skill_used_count`, for activity recorded while members had Chat and Cowork unified turned on. Approximate (typical error <2%) in date-range mode. Null on aggregated rows where a distinct count cannot be computed.

### Beta Analytics Skill Chat Cowork Unified Sessions Metrics

- `BetaAnalyticsSkillChatCoworkUnifiedSessionsMetrics object`

  A skill's use in Cowork sessions recorded while members had Chat
  and Cowork unified turned on.

  - `distinct_session_skill_used_count: number or null`

    Same measure as `cowork_metrics.distinct_session_skill_used_count`, for activity recorded while members had Chat and Cowork unified turned on. Approximate (typical error <2%) in date-range mode. Null on aggregated rows where a distinct count cannot be computed.

### Beta Analytics Skill Chat Metrics

- `BetaAnalyticsSkillChatMetrics object`

  Claude.ai activity metrics for a single skill on a given day.

  - `distinct_conversation_skill_used_count: number or null`

    Number of distinct conversations in which the skill was used. A skill counts as used only when it is explicitly activated — the model (or the user, via the skill's slash command) invokes it, reading its instructions into context as part of that activation. Skills that are merely installed or listed as available, or whose content reaches the context without an activation (preloaded, hook-injected, or read as a plain file), are not counted. Approximate (typical error <2%) in date-range mode. Null on aggregated rows where a distinct count cannot be computed.

### Beta Analytics Skill Claude Code Metrics

- `BetaAnalyticsSkillClaudeCodeMetrics object`

  Claude Code activity metrics for a single skill on a given day.

  - `distinct_session_skill_used_count: number or null`

    Number of distinct Claude Code sessions in which the skill was used. A skill counts as used only when it is explicitly activated — the model (or the user, via the skill's slash command) invokes it, reading its instructions into context as part of that activation. Skills that are merely installed or listed as available, or whose content reaches the context without an activation (preloaded, hook-injected, or read as a plain file), are not counted. Approximate (typical error <2%) in date-range mode. Null on aggregated rows where a distinct count cannot be computed.

### Beta Analytics Skill Cowork Metrics

- `BetaAnalyticsSkillCoworkMetrics object`

  Cowork activity metrics for a single skill on a given day.

  - `distinct_session_skill_used_count: number or null`

    Number of distinct Cowork sessions in which the skill was used. A skill counts as used only when it is explicitly activated — the model (or the user, via the skill's slash command) invokes it, reading its instructions into context as part of that activation. Skills that are merely installed or listed as available, or whose content reaches the context without an activation (preloaded, hook-injected, or read as a plain file), are not counted. Approximate (typical error <2%) in date-range mode. Null on aggregated rows where a distinct count cannot be computed.

### Beta Analytics Skill Group By

- `BetaAnalyticsSkillGroupBy = "product" or "rbac_group_id" or "user_id"`

  A dimension to group skill activity by.

  - `"product"`

  - `"rbac_group_id"`

  - `"user_id"`

### Beta Analytics Skill Office Metrics

- `BetaAnalyticsSkillOfficeMetrics object`

  Office Agent activity metrics for a single skill on a given day, broken out by Office product.

  - `excel: BetaAnalyticsSkillOfficeProductMetrics`

    Office Agent activity metrics for a single skill on a given day within one Office product.

    - `distinct_session_skill_used_count: number or null`

      Number of distinct Office Agent sessions in which the skill was used. A skill counts as used only when it is explicitly activated — the model (or the user, via the skill's slash command) invokes it, reading its instructions into context as part of that activation. Skills that are merely installed or listed as available, or whose content reaches the context without an activation (preloaded, hook-injected, or read as a plain file), are not counted. Approximate (typical error <2%) in date-range mode. Null on aggregated rows where a distinct count cannot be computed.

  - `outlook: BetaAnalyticsSkillOfficeProductMetrics`

    Office Agent activity metrics for a single skill on a given day within one Office product.

  - `powerpoint: BetaAnalyticsSkillOfficeProductMetrics`

    Office Agent activity metrics for a single skill on a given day within one Office product.

  - `word: BetaAnalyticsSkillOfficeProductMetrics`

    Office Agent activity metrics for a single skill on a given day within one Office product.

### Beta Analytics Skill Office Product Metrics

- `BetaAnalyticsSkillOfficeProductMetrics object`

  Office Agent activity metrics for a single skill on a given day within one Office product.

  - `distinct_session_skill_used_count: number or null`

    Number of distinct Office Agent sessions in which the skill was used. A skill counts as used only when it is explicitly activated — the model (or the user, via the skill's slash command) invokes it, reading its instructions into context as part of that activation. Skills that are merely installed or listed as available, or whose content reaches the context without an activation (preloaded, hook-injected, or read as a plain file), are not counted. Approximate (typical error <2%) in date-range mode. Null on aggregated rows where a distinct count cannot be computed.

### Beta Analytics Speed

- `BetaAnalyticsSpeed = "fast" or "standard"`

  - `"fast"`

  - `"standard"`

### Beta Analytics Time Bucket Width

- `BetaAnalyticsTimeBucketWidth = "1d" or "1h" or "1m"`

  - `"1d"`

  - `"1h"`

  - `"1m"`

### Beta Analytics Token Type

- `BetaAnalyticsTokenType = "cache_creation.ephemeral_1h_input_tokens" or "cache_creation.ephemeral_5m_input_tokens" or "cache_read_input_tokens" or 2 more`

  - `"cache_creation.ephemeral_1h_input_tokens"`

  - `"cache_creation.ephemeral_5m_input_tokens"`

  - `"cache_read_input_tokens"`

  - `"output_tokens"`

  - `"uncached_input_tokens"`

### Beta Analytics Tool Action Counts

- `BetaAnalyticsToolActionCounts object`

  Accepted/rejected counts for a single Claude Code tool type.

  - `accepted_count: number`

    Number of tool proposals accepted

  - `rejected_count: number`

    Number of tool proposals rejected

### Beta Analytics Tool Actions

- `BetaAnalyticsToolActions object`

  Per-tool accepted/rejected counts for Claude Code file modification tools.

  - `edit_tool: BetaAnalyticsToolActionCounts`

    Accepted/rejected counts for a single Claude Code tool type.

    - `accepted_count: number`

      Number of tool proposals accepted

    - `rejected_count: number`

      Number of tool proposals rejected

  - `multi_edit_tool: BetaAnalyticsToolActionCounts`

    Accepted/rejected counts for a single Claude Code tool type.

  - `notebook_edit_tool: BetaAnalyticsToolActionCounts`

    Accepted/rejected counts for a single Claude Code tool type.

  - `write_tool: BetaAnalyticsToolActionCounts`

    Accepted/rejected counts for a single Claude Code tool type.

### Beta Analytics Usage Bucketed Result

- `BetaAnalyticsUsageBucketedResult object`

  - `cache_creation: BetaCacheCreation`

    The number of input tokens for cache creation.

    - `ephemeral_1h_input_tokens: number`

      The number of input tokens used to create the 1 hour cache entry.

      default: 0, minimum: 0

    - `ephemeral_5m_input_tokens: number`

      The number of input tokens used to create the 5 minute cache entry.

      default: 0, minimum: 0

  - `cache_read_input_tokens: number`

    The number of input tokens read from the cache.

  - `claude_tag_category: BetaAnalyticsClaudeTagCategory or null`

    Claude Tag (Claude in Slack) spend category: `engaged` (a person addressed Claude in a channel or thread), `proactive` (Claude responded without being addressed), `scheduled` (a scheduled routine ran), `monitoring` (Claude watching a channel it was asked to monitor), or `dm` (direct messages with Claude). Populated only when `claude_tag_category` is in `group_by[]`; null for usage that is not Claude Tag. New categories may be added over time.

    - `"dm"`

    - `"engaged"`

    - `"monitoring"`

    - `"proactive"`

    - `"scheduled"`

  - `claude_tag_user_id: string or null`

    Slack user ID (for example `U0123ABCDEF`) of the member the Claude Tag (Claude in Slack) usage is attributed to, not a claude.ai user ID. Populated only when `claude_tag_user_id` is in `group_by[]`; null for usage that is not Claude Tag and for Claude Tag usage that is not attributed to a single user (for example `monitoring`, and `proactive` usage Claude initiated), so per-user rows can sum to less than the Claude Tag total. Cannot be combined with `group_by[]=rbac_group_id` or the `rbac_group_ids[]` filter.

  - `context_window: BetaAnalyticsContextWindow or null`

    Context-window pricing tier of the usage or cost. Null unless `context_window` is in `group_by[]`; it can also be null on grouped rows with no context-window tier, such as code execution.

    - `"0-200k"`

    - `"200k-1M"`

  - `inference_geo: "global" or "us" or null`

    Inference region of the usage or cost. Null unless `inference_geo` is in `group_by[]`; it can also be null on grouped rows where the region is not set (the rows that `inference_geos[]=not_available` matches).

    - `"global"`

    - `"us"`

  - `model: string or null`

    Model that produced the usage or cost, as a model name in the form the `models[]` filter accepts (for example, `claude-opus-5-5`). Null unless `model` is in `group_by[]`; it can also be null on grouped rows whose usage or cost is not attributed to a specific model, such as code execution or some flat fees.

  - `output_tokens: number`

    The number of output tokens generated.

  - `product: string or null`

    Product surface that produced the usage or cost. Null unless product is in `group_by[]`; it can also be null on grouped rows whose usage cannot be attributed to a known surface. Values include `chat`, `claude_code`, `cowork`, `office_agent`, `claude_in_chrome`, `claude_design`, `claude-tag`, `chat_cowork_unified`, `claude_meetings`, and `science`. `claude-tag` is Claude Tag, the Claude product in Slack. `chat_cowork_unified` is Chat and Cowork unified, Cowork's features inside claude.ai chat: chat and Cowork usage by a member who has it turned on is reported under this value instead of `chat` or `cowork`. It is accepted as a filter only where Chat and Cowork unified is available. `claude_meetings` is work that Claude Meetings runs for the organization rather than for a user account. Some of that work is reported under `claude_code` instead, including work from before the organization's reports began to show `claude_meetings`. Other Claude Meetings usage, such as Claude using a member's connectors in a meeting, is reported as a member's own usage and not under `claude_meetings`. `science` is Claude Science. Use of the Claude Science plugin in chat and Cowork can be reported under `chat`, `cowork`, or `chat_cowork_unified` instead. `cc_security_autopatch` is work that Claude Security runs for the organization. Some unattributed usage is reported as "other".

  - `rbac_group_id: string or null`

    RBAC group (team) the usage is attributed to, in the public tagged `rbac_group_...` spelling — the same spelling the activity resources use for this key, so the same team has one id across resources and it round-trips as an `rbac_group_ids[]` filter value. Populated only when `rbac_group_id` is in `group_by[]`. Any-membership semantics: a user in several groups contributes their full usage to each of those groups' rows, so the named-group rows overlap and their sum can exceed the org total. A null value is the single unassigned row: users in no group on that (UTC) day. For the true org total, run the same query without `group_by[]`.

  - `requests: number or null`

    Number of API requests in this row's scope. For sandbox / code-execution events, this counts execution spans rather than HTTP requests (these rows surface with `product: null`).

  - `server_tool_use: BetaAnalyticsServerToolUse`

    Server-side tool usage metrics.

    - `web_search_requests: number`

      The number of web search requests made.

  - `slack_channel_id: string or null`

    Slack channel the usage originated from. Populated only when `slack_channel_id` is in `group_by[]`; null for usage outside Slack, for some Claude Tag usage that has no channel recorded, and for usage recorded before channel attribution was enabled.

  - `speed: "fast" or "standard" or null`

    Inference speed mode of the usage or cost: `fast` or `standard`. Null unless `speed` is in `group_by[]`.

    - `"fast"`

    - `"standard"`

  - `uncached_input_tokens: number`

    The number of uncached input tokens processed.

### Beta Analytics Usage Cost Inference Geo

- `BetaAnalyticsUsageCostInferenceGeo = "global" or "us"`

  - `"global"`

  - `"us"`

### Beta Analytics Usage Cost Product Filter

- `BetaAnalyticsUsageCostProductFilter = "chat" or "chat_cowork_unified" or "claude_code" or 11 more`

  Publicly documented product surfaces. `claude_tag` is Claude Tag, the Claude product in Slack. `chat_cowork_unified` is Chat and Cowork unified, Cowork's features inside claude.ai chat: chat and Cowork usage by a member who has it turned on is reported under this value instead of `chat` or `cowork`. It is accepted as a filter only where Chat and Cowork unified is available. `claude_meetings` is work that Claude Meetings runs for the organization rather than for a user account. Some of that work is reported under `claude_code` instead, including work from before the organization's reports began to show `claude_meetings`. Other Claude Meetings usage, such as Claude using a member's connectors in a meeting, is reported as a member's own usage and not under `claude_meetings`. `science` is Claude Science. Use of the Claude Science plugin in chat and Cowork can be reported under `chat`, `cowork`, or `chat_cowork_unified` instead.

  - `"chat"`

  - `"chat_cowork_unified"`

  - `"claude_code"`

  - `"claude_console"`

  - `"claude_design"`

  - `"claude_in_chrome"`

  - `"claude_meetings"`

  - `"claude_tag"`

  - `"cowork"`

  - `"managed_agents_api"`

  - `"message_batches_api"`

  - `"messages_api"`

  - `"office_agent"`

  - `"science"`

### Beta Analytics Usage Cost Sort Order

- `BetaAnalyticsUsageCostSortOrder = "asc" or "desc"`

  - `"asc"`

  - `"desc"`

### Beta Analytics Usage Report Time Bucket

- `BetaAnalyticsUsageReportTimeBucket object`

  - `ending_at: string`

    End of the time bucket (exclusive) in RFC 3339 format.

    format: date-time

  - `results: array of BetaAnalyticsUsageBucketedResult`

    Rows for this time bucket. Empty when the bucket has no data; otherwise a single combined row when `group_by[]` is omitted, or one row per group (subject to the per-bucket group cap described on the `group_by[]` parameter).

    - `cache_creation: BetaCacheCreation`

      The number of input tokens for cache creation.

      - `ephemeral_1h_input_tokens: number`

        The number of input tokens used to create the 1 hour cache entry.

        default: 0, minimum: 0

      - `ephemeral_5m_input_tokens: number`

        The number of input tokens used to create the 5 minute cache entry.

        default: 0, minimum: 0

    - `cache_read_input_tokens: number`

      The number of input tokens read from the cache.

    - `claude_tag_category: BetaAnalyticsClaudeTagCategory or null`

      Claude Tag (Claude in Slack) spend category: `engaged` (a person addressed Claude in a channel or thread), `proactive` (Claude responded without being addressed), `scheduled` (a scheduled routine ran), `monitoring` (Claude watching a channel it was asked to monitor), or `dm` (direct messages with Claude). Populated only when `claude_tag_category` is in `group_by[]`; null for usage that is not Claude Tag. New categories may be added over time.

      - `"dm"`

      - `"engaged"`

      - `"monitoring"`

      - `"proactive"`

      - `"scheduled"`

    - `claude_tag_user_id: string or null`

      Slack user ID (for example `U0123ABCDEF`) of the member the Claude Tag (Claude in Slack) usage is attributed to, not a claude.ai user ID. Populated only when `claude_tag_user_id` is in `group_by[]`; null for usage that is not Claude Tag and for Claude Tag usage that is not attributed to a single user (for example `monitoring`, and `proactive` usage Claude initiated), so per-user rows can sum to less than the Claude Tag total. Cannot be combined with `group_by[]=rbac_group_id` or the `rbac_group_ids[]` filter.

    - `context_window: BetaAnalyticsContextWindow or null`

      Context-window pricing tier of the usage or cost. Null unless `context_window` is in `group_by[]`; it can also be null on grouped rows with no context-window tier, such as code execution.

      - `"0-200k"`

      - `"200k-1M"`

    - `inference_geo: "global" or "us" or null`

      Inference region of the usage or cost. Null unless `inference_geo` is in `group_by[]`; it can also be null on grouped rows where the region is not set (the rows that `inference_geos[]=not_available` matches).

      - `"global"`

      - `"us"`

    - `model: string or null`

      Model that produced the usage or cost, as a model name in the form the `models[]` filter accepts (for example, `claude-opus-5-5`). Null unless `model` is in `group_by[]`; it can also be null on grouped rows whose usage or cost is not attributed to a specific model, such as code execution or some flat fees.

    - `output_tokens: number`

      The number of output tokens generated.

    - `product: string or null`

      Product surface that produced the usage or cost. Null unless product is in `group_by[]`; it can also be null on grouped rows whose usage cannot be attributed to a known surface. Values include `chat`, `claude_code`, `cowork`, `office_agent`, `claude_in_chrome`, `claude_design`, `claude-tag`, `chat_cowork_unified`, `claude_meetings`, and `science`. `claude-tag` is Claude Tag, the Claude product in Slack. `chat_cowork_unified` is Chat and Cowork unified, Cowork's features inside claude.ai chat: chat and Cowork usage by a member who has it turned on is reported under this value instead of `chat` or `cowork`. It is accepted as a filter only where Chat and Cowork unified is available. `claude_meetings` is work that Claude Meetings runs for the organization rather than for a user account. Some of that work is reported under `claude_code` instead, including work from before the organization's reports began to show `claude_meetings`. Other Claude Meetings usage, such as Claude using a member's connectors in a meeting, is reported as a member's own usage and not under `claude_meetings`. `science` is Claude Science. Use of the Claude Science plugin in chat and Cowork can be reported under `chat`, `cowork`, or `chat_cowork_unified` instead. `cc_security_autopatch` is work that Claude Security runs for the organization. Some unattributed usage is reported as "other".

    - `rbac_group_id: string or null`

      RBAC group (team) the usage is attributed to, in the public tagged `rbac_group_...` spelling — the same spelling the activity resources use for this key, so the same team has one id across resources and it round-trips as an `rbac_group_ids[]` filter value. Populated only when `rbac_group_id` is in `group_by[]`. Any-membership semantics: a user in several groups contributes their full usage to each of those groups' rows, so the named-group rows overlap and their sum can exceed the org total. A null value is the single unassigned row: users in no group on that (UTC) day. For the true org total, run the same query without `group_by[]`.

    - `requests: number or null`

      Number of API requests in this row's scope. For sandbox / code-execution events, this counts execution spans rather than HTTP requests (these rows surface with `product: null`).

    - `server_tool_use: BetaAnalyticsServerToolUse`

      Server-side tool usage metrics.

      - `web_search_requests: number`

        The number of web search requests made.

    - `slack_channel_id: string or null`

      Slack channel the usage originated from. Populated only when `slack_channel_id` is in `group_by[]`; null for usage outside Slack, for some Claude Tag usage that has no channel recorded, and for usage recorded before channel attribution was enabled.

    - `speed: "fast" or "standard" or null`

      Inference speed mode of the usage or cost: `fast` or `standard`. Null unless `speed` is in `group_by[]`.

      - `"fast"`

      - `"standard"`

    - `uncached_input_tokens: number`

      The number of uncached input tokens processed.

  - `starting_at: string`

    Start of the time bucket (inclusive) in RFC 3339 format.

    format: date-time

### Beta Analytics Usage Users Item

- `BetaAnalyticsUsageUsersItem object`

  - `actor: BetaAnalyticsUserActor`

    The user this row's usage or cost is attributed to. Always a `user_actor`.

    - `BetaAnalyticsUserActor object`

      - `type: "user_actor"`

        Actor type. Always `"user_actor"`.

      - `deleted: boolean`

        True when the account has been deleted, or when the user is no longer a member of the organization or its associated organizations (for example, their membership was removed or they were deprovisioned via your identity provider). `email_address` and `name` follow the rules described on those fields. The `user_id` is still populated for reconciliation.

      - `email_address: string or null`

        The user's email address, including for most users who are no longer members of the organization or its associated organizations. Null when the account has been deleted and for system-minted service accounts, which have no person's mailbox behind them (check `name`). Can also be withheld (null) for a user who is no longer a member.

      - `name: string or null`

        The user's full name. Null when the user has not set a name. Returns `"Deleted User"` when the account itself has been deleted, or when the user is no longer a member of the organization or its associated organizations and the organization has chosen to hide the names of removed users. Otherwise, the name stays populated for removed users, unless `email_address` is withheld. The name is then null too. Rows for system-minted service accounts render the service name (for example, `"Claude Security"`) or null.

      - `user_id: string`

        Tagged user ID.

  - `cache_creation: BetaCacheCreation`

    The number of input tokens for cache creation.

    - `ephemeral_1h_input_tokens: number`

      The number of input tokens used to create the 1 hour cache entry.

      default: 0, minimum: 0

    - `ephemeral_5m_input_tokens: number`

      The number of input tokens used to create the 5 minute cache entry.

      default: 0, minimum: 0

  - `cache_read_input_tokens: number`

    The number of input tokens read from the cache.

  - `claude_tag_category: BetaAnalyticsClaudeTagCategory or null`

    Claude Tag (Claude in Slack) spend category: `engaged` (a person addressed Claude in a channel or thread), `proactive` (Claude responded without being addressed), `scheduled` (a scheduled routine ran), `monitoring` (Claude watching a channel it was asked to monitor), or `dm` (direct messages with Claude). Populated only when `claude_tag_category` is in `group_by[]`; null for usage that is not Claude Tag. New categories may be added over time.

    - `"dm"`

    - `"engaged"`

    - `"monitoring"`

    - `"proactive"`

    - `"scheduled"`

  - `claude_tag_user_id: string or null`

    Slack user ID (for example `U0123ABCDEF`) of the member the Claude Tag (Claude in Slack) usage is attributed to, not a claude.ai user ID. Populated only when `claude_tag_user_id` is in `group_by[]`; null for usage that is not Claude Tag and for Claude Tag usage that is not attributed to a single user (for example `monitoring`, and `proactive` usage Claude initiated), so per-user rows can sum to less than the Claude Tag total. Cannot be combined with `group_by[]=rbac_group_id` or the `rbac_group_ids[]` filter.

  - `context_window: BetaAnalyticsContextWindow or null`

    Context-window pricing tier of the usage or cost. Null unless `context_window` is in `group_by[]`; it can also be null on grouped rows with no context-window tier, such as code execution.

    - `"0-200k"`

    - `"200k-1M"`

  - `ending_at: string or null`

    End of the row's UTC time bucket (exclusive), as an RFC 3339 timestamp; equal to `starting_at` plus one `bucket_width`. Null unless `bucket_width` is set.

    format: date-time

  - `inference_geo: "global" or "us" or null`

    Inference region of the usage or cost. Null unless `inference_geo` is in `group_by[]`; it can also be null on grouped rows where the region is not set (the rows that `inference_geos[]=not_available` matches).

    - `"global"`

    - `"us"`

  - `model: string or null`

    Model that produced the usage or cost, as a model name in the form the `models[]` filter accepts (for example, `claude-opus-5-5`). Null unless `model` is in `group_by[]`; it can also be null on grouped rows whose usage or cost is not attributed to a specific model, such as code execution or some flat fees.

  - `output_tokens: number`

    The number of output tokens generated.

  - `product: string or null`

    Product surface that produced the usage or cost. Null unless product is in `group_by[]`; it can also be null on grouped rows whose usage cannot be attributed to a known surface. Values include `chat`, `claude_code`, `cowork`, `office_agent`, `claude_in_chrome`, `claude_design`, `claude-tag`, `chat_cowork_unified`, `claude_meetings`, and `science`. `claude-tag` is Claude Tag, the Claude product in Slack. `chat_cowork_unified` is Chat and Cowork unified, Cowork's features inside claude.ai chat: chat and Cowork usage by a member who has it turned on is reported under this value instead of `chat` or `cowork`. It is accepted as a filter only where Chat and Cowork unified is available. `claude_meetings` is work that Claude Meetings runs for the organization rather than for a user account. Some of that work is reported under `claude_code` instead, including work from before the organization's reports began to show `claude_meetings`. Other Claude Meetings usage, such as Claude using a member's connectors in a meeting, is reported as a member's own usage and not under `claude_meetings`. `science` is Claude Science. Use of the Claude Science plugin in chat and Cowork can be reported under `chat`, `cowork`, or `chat_cowork_unified` instead. `cc_security_autopatch` is work that Claude Security runs for the organization. Some unattributed usage is reported as "other".

  - `rbac_group_id: string or null`

    RBAC group (team) the usage is attributed to, in the public tagged `rbac_group_...` spelling — the same spelling the activity resources use for this key, so the same team has one id across resources and it round-trips as an `rbac_group_ids[]` filter value. Populated only when `rbac_group_id` is in `group_by[]`. Any-membership semantics: a user in several groups contributes their full usage to each of those groups' rows, so the named-group rows overlap and their sum can exceed the org total. A null value is the single unassigned row: users in no group on that (UTC) day. For the true org total, run the same query without `group_by[]`.

  - `requests: number or null`

    Number of API requests in this row's scope. For sandbox / code-execution events, this counts execution spans rather than HTTP requests (these rows surface with `product: null`).

  - `server_tool_use: BetaAnalyticsServerToolUse`

    Server-side tool usage metrics.

    - `web_search_requests: number`

      The number of web search requests made.

  - `slack_channel_id: string or null`

    Slack channel the usage originated from. Populated only when `slack_channel_id` is in `group_by[]`; null for usage outside Slack, for some Claude Tag usage that has no channel recorded, and for usage recorded before channel attribution was enabled.

  - `speed: "fast" or "standard" or null`

    Inference speed mode of the usage or cost: `fast` or `standard`. Null unless `speed` is in `group_by[]`.

    - `"fast"`

    - `"standard"`

  - `starting_at: string or null`

    Start of the row's UTC time bucket (inclusive), as an RFC 3339 timestamp. Null unless `bucket_width` is set; without `bucket_width`, each row aggregates the requested range with `starting_at` and `ending_at` each rounded down to the hour.

    format: date-time

  - `total_tokens: number`

    Total token count across all token types. This is the value the default `order_by` (`total_tokens`) sorts on.

  - `uncached_input_tokens: number`

    The number of uncached input tokens processed.

### Beta Analytics User

- `BetaAnalyticsUser object`

  A user in the organization, identified by tagged id and email address.

  - `type: "user"`

    Object type. Always `user`.

    default: user

  - `id: string`

    Tagged user identifier (e.g. `user_...`)

  - `email_address: string`

    Email address of the user

### Beta Analytics User Activity

- `BetaAnalyticsUserActivity object`

  Per-user activity data for a given day.

  - `chat_metrics: BetaAnalyticsChatMetrics`

    Claude.ai activity metrics for a single user on a given day.

    - `connectors_used_count: number`

      Number of MCP connector invocations.

    - `distinct_artifacts_created_count: number`

      Number of distinct artifacts created. Exact in date-range mode: a creation belongs to exactly one day, so the per-day counts never overlap and their sum over the window is the exact count of distinct creations in it.

    - `distinct_connectors_used_count: number or null`

      Distinct claude.ai connectors this user used. Excludes calls whose connector could not be identified and all calls from organizations with zero data retention. Approximate (typical error <2%) in date-range mode. Null on aggregated rows where a distinct count cannot be computed.

    - `distinct_conversation_count: number or null`

      Number of distinct conversations the user participated in. Approximate (typical error <2%) in date-range mode. Null on aggregated rows where a distinct count cannot be computed.

    - `distinct_files_uploaded_count: number or null`

      Number of distinct files linked to the user. This includes files they upload and images Claude's tools return while it works, but usually not files Claude delivers to them in Chat. An image or PDF uploaded to a chat while code execution and file creation is on often counts as two files. Long text pasted into Chat usually counts as one file. Approximate (typical error <2%) in date-range mode. Null on aggregated rows where a distinct count cannot be computed.

    - `distinct_projects_created_count: number`

      Number of distinct projects created. Exact in date-range mode: a creation belongs to exactly one day, so the per-day counts never overlap and their sum over the window is the exact count of distinct creations in it.

    - `distinct_projects_used_count: number or null`

      Number of distinct projects used. Approximate (typical error <2%) in date-range mode. Null on aggregated rows where a distinct count cannot be computed.

    - `distinct_shared_artifacts_viewed_count: number or null`

      Number of distinct shared artifacts the user viewed. Approximate (typical error <2%) in date-range mode. Null on aggregated rows where a distinct count cannot be computed.

    - `distinct_skills_used_count: number or null`

      Number of distinct skills used. Approximate (typical error <2%) in date-range mode. Null on aggregated rows where a distinct count cannot be computed.

    - `message_count: number`

      Number of messages sent

    - `shared_conversations_viewed_count: number`

      Number of times the user opened a shared conversation in a project

    - `thinking_message_count: number`

      Number of messages that used extended thinking

  - `claude_apps_tagged_request_count: number or null`

    Number of the user's requests to Claude models that ran under a tag, across all products. A request in a project counts if the project has a tag. Any other request counts if its chat or session has one. A recent day's count can still grow. Null if tags aren't available to the organization, the date range is over 31 days, rows are grouped, the request filters by `rbac_group_id` or `project_id`, or the counts can't be read.

  - `claude_code_metrics: BetaAnalyticsClaudeCodeMetrics`

    Claude Code activity metrics for a single user on a given day.

    - `core_metrics: BetaAnalyticsCoreCodeMetrics`

      Core Claude Code activity metrics for a single user on a given day.

      - `artifacts_created_count: number`

        Number of artifacts created in Claude Code sessions: an artifact counts once, on the day a session first saves it. Counted from 2026-08-17; 0 on earlier days. Exact in date-range mode: a creation belongs to exactly one day, so the per-day counts never overlap and their sum over the window is the exact count of distinct creations in it.

      - `commit_count: number`

        Number of commits made via Claude Code

      - `distinct_session_count: number or null`

        Number of distinct Claude Code sessions. On aggregated rows and in date-range mode: summed per-day distinct counts. A session essentially never spans a UTC day, so the sum is in practice the true distinct count.

      - `lines_of_code: BetaAnalyticsLinesOfCode`

        Lines of code added and removed via Claude Code.

        - `added_count: number`

          Lines of code added

        - `removed_count: number`

          Lines of code removed

      - `pull_request_count: number`

        Number of pull requests created via Claude Code

    - `tool_actions: BetaAnalyticsToolActions`

      Per-tool accepted/rejected counts for Claude Code file modification tools.

      - `edit_tool: BetaAnalyticsToolActionCounts`

        Accepted/rejected counts for a single Claude Code tool type.

        - `accepted_count: number`

          Number of tool proposals accepted

        - `rejected_count: number`

          Number of tool proposals rejected

      - `multi_edit_tool: BetaAnalyticsToolActionCounts`

        Accepted/rejected counts for a single Claude Code tool type.

      - `notebook_edit_tool: BetaAnalyticsToolActionCounts`

        Accepted/rejected counts for a single Claude Code tool type.

      - `write_tool: BetaAnalyticsToolActionCounts`

        Accepted/rejected counts for a single Claude Code tool type.

  - `connector_file_download_count: number or null`

    Number of completed connector file downloads by the user, into any product. File content that a connector takes or returns inside a tool call does not count, which leaves out the Google Drive, Gmail and Microsoft 365 connectors. A transfer on a day when the user had no other activity is not reported. Null if the organization has a customer-managed encryption key, on a row filtered by project, when no covered day was measured, and when the value cannot be read for the request. Counted from 2026-12-14; a date range that starts earlier covers only the days since.

  - `connector_file_upload_count: number or null`

    Number of completed connector file uploads by the user, from any product. File content that a connector takes or returns inside a tool call does not count, which leaves out the Google Drive, Gmail and Microsoft 365 connectors. A transfer on a day when the user had no other activity is not reported. Null if the organization has a customer-managed encryption key, on a row filtered by project, when no covered day was measured, and when the value cannot be read for the request. Counted from 2026-12-14; a date range that starts earlier covers only the days since.

  - `cowork_metrics: BetaAnalyticsCoworkMetrics`

    Cowork activity metrics for a single user on a given day.

    - `action_count: number`

      Number of tool actions completed in Cowork sessions

    - `artifacts_created_count: number`

      Number of artifacts created in Cowork sessions: an artifact counts once, on the day a session first saves it. Counted from 2026-08-17; 0 on earlier days. Exact in date-range mode: a creation belongs to exactly one day, so the per-day counts never overlap and their sum over the window is the exact count of distinct creations in it.

    - `connectors_used_count: number`

      Total number of connector invocations in Cowork sessions

    - `dispatch_turn_count: number`

      Number of Dispatch (background agent) turns completed

    - `distinct_connectors_used_count: number or null`

      Number of distinct connectors used in Cowork sessions. Approximate (typical error <2%) in date-range mode. Null on aggregated rows where a distinct count cannot be computed.

    - `distinct_plugins_used_count: number or null`

      Number of distinct plugins used in Cowork sessions. Null while Cowork plugin-use metrics are not enabled for this organization. Approximate (typical error <2%) in date-range mode. Null on aggregated rows where a distinct count cannot be computed.

    - `distinct_session_count: number or null`

      Number of distinct Cowork sessions. Approximate (typical error <2%) in date-range mode. Null on aggregated rows where a distinct count cannot be computed.

    - `distinct_skills_used_count: number or null`

      Number of distinct skills used in Cowork sessions. Approximate (typical error <2%) in date-range mode. Null on aggregated rows where a distinct count cannot be computed.

    - `edit_tool_count: number or null`

      Number of successful Edit tool calls in Cowork sessions. Null while the file-edit metrics are not enabled for this organization.

    - `file_edit_count: number or null`

      Number of successful file-edit tool calls (Edit, MultiEdit, Write, NotebookEdit) in Cowork sessions. Null, never 0, while the file-edit metrics are not enabled for this organization.

    - `message_count: number`

      Number of messages sent in Cowork sessions

    - `multi_edit_tool_count: number or null`

      Number of successful MultiEdit tool calls in Cowork sessions. Null while the file-edit metrics are not enabled for this organization.

    - `notebook_edit_tool_count: number or null`

      Number of successful NotebookEdit tool calls in Cowork sessions. Null while the file-edit metrics are not enabled for this organization.

    - `plugins_used_count: number or null`

      Total number of plugin invocations in Cowork sessions. Null while Cowork plugin-use metrics are not enabled for this organization.

    - `sessions_with_file_edits_count: number or null`

      Number of distinct Cowork sessions with at least one successful file-edit tool call. Null while the file-edit metrics are not enabled for this organization. Approximate (typical error <2%) in date-range mode. Null on aggregated rows where a distinct count cannot be computed.

    - `skills_used_count: number`

      Total number of skill invocations in Cowork sessions

    - `write_tool_count: number or null`

      Number of successful Write tool calls in Cowork sessions. Null while the file-edit metrics are not enabled for this organization.

  - `design_metrics: BetaAnalyticsDesignMetrics`

    Claude Design activity metrics for a single user on a given day.

    - `distinct_projects_created_count: number`

      Number of distinct Claude Design projects created. Exact in date-range mode: a creation belongs to exactly one day, so the per-day counts never overlap and their sum over the window is the exact count of distinct creations in it.

    - `distinct_projects_used_count: number or null`

      Number of distinct Claude Design projects the user worked in. Approximate (typical error <2%) in date-range mode. Null on aggregated rows where a distinct count cannot be computed.

    - `distinct_session_count: number or null`

      Number of distinct Claude Design sessions. Approximate (typical error <2%) in date-range mode. Null on aggregated rows where a distinct count cannot be computed.

    - `message_count: number`

      Number of messages sent in Claude Design sessions

  - `distinct_user_count: number or null`

    Number of distinct active users represented by this row. Only set for grouped rollups (`group_by[]`); null for per-user rows. In date-range mode, recomputed as an exact distinct count of the group's active members over the requested window, never a sum of per-day values.

  - `office_metrics: BetaAnalyticsOfficeMetrics`

    Office Agent activity metrics for a single user on a given day, broken out by Office product.

    - `excel: BetaAnalyticsOfficeProductMetrics`

      Office Agent activity metrics for a single user on a given day within one Office product.

      - `connectors_used_count: number`

        Number of MCP connector invocations

      - `distinct_connectors_used_count: number or null`

        Number of distinct MCP connectors used. Approximate (typical error <2%) in date-range mode. Null on aggregated rows where a distinct count cannot be computed.

      - `distinct_session_count: number or null`

        Number of distinct Office Agent sessions. Approximate (typical error <2%) in date-range mode. Null on aggregated rows where a distinct count cannot be computed.

      - `distinct_skills_used_count: number or null`

        Number of distinct skills used. Approximate (typical error <2%) in date-range mode. Null on aggregated rows where a distinct count cannot be computed.

      - `message_count: number`

        Number of messages sent

      - `skills_used_count: number`

        Number of skill invocations

    - `outlook: BetaAnalyticsOfficeProductMetrics`

      Office Agent activity metrics for a single user on a given day within one Office product.

    - `powerpoint: BetaAnalyticsOfficeProductMetrics`

      Office Agent activity metrics for a single user on a given day within one Office product.

    - `word: BetaAnalyticsOfficeProductMetrics`

      Office Agent activity metrics for a single user on a given day within one Office product.

  - `science_metrics: BetaAnalyticsScienceMetrics`

    Claude Science activity metrics for a single user on a given day.

    - `delegation_count: number`

      Number of delegations (handoffs to a specialized agent) in Claude Science sessions

    - `distinct_session_count: number or null`

      Number of distinct Claude Science sessions. Approximate (typical error <2%) in date-range mode. Null on aggregated rows where a distinct count cannot be computed.

    - `message_count: number`

      Number of messages sent in Claude Science sessions

    - `remote_compute_job_count: number`

      Number of remote compute jobs launched from Claude Science sessions

    - `skills_used_count: number`

      Total number of skill invocations in Claude Science sessions

  - `user: BetaAnalyticsUser or null`

    The user this row describes. Null on rows aggregated across users.

    - `type: "user"`

      Object type. Always `user`.

      default: user

    - `id: string`

      Tagged user identifier (e.g. `user_...`)

    - `email_address: string`

      Email address of the user

  - `web_search_count: number`

    Number of web searches performed

  - `chat_cowork_unified_metrics: optional BetaAnalyticsChatCoworkUnifiedMetrics or null`

    Activity recorded while the member had Chat and Cowork unified (Cowork's features inside claude.ai chat) turned on, split into `chat` (chat activity) and `sessions` (Cowork activity). Omitted from the response where Chat and Cowork unified is not available.

    - `chat: BetaAnalyticsChatCoworkUnifiedChatMetrics`

      Chat activity recorded while members had Chat and Cowork unified turned
      on.

      - `connectors_used_count: number`

        Same measure as `chat_metrics.connectors_used_count`, for activity recorded while members had Chat and Cowork unified turned on.

      - `distinct_artifacts_created_count: number`

        Same measure as `chat_metrics.distinct_artifacts_created_count`, for activity recorded while members had Chat and Cowork unified turned on. Exact in date-range mode: a creation belongs to exactly one day, so the per-day counts never overlap and their sum over the window is the exact count of distinct creations in it.

      - `distinct_connectors_used_count: number or null`

        Same measure as `chat_metrics.distinct_connectors_used_count`, for activity recorded while members had Chat and Cowork unified turned on. Approximate (typical error <2%) in date-range mode. Null on aggregated rows where a distinct count cannot be computed.

      - `distinct_conversation_count: number or null`

        Number of distinct chat conversations the user participated in while they had Chat and Cowork unified turned on. A chat can be left out on a day when all its messages count in `sessions.message_count`. Approximate (typical error <2%) in date-range mode. Null on aggregated rows where a distinct count cannot be computed.

      - `distinct_files_uploaded_count: number or null`

        Number of distinct files linked to the user while they had Chat and Cowork unified turned on, such as files they upload and images Claude's tools return while it works. Unlike `chat_metrics.distinct_files_uploaded_count`, it often includes files Claude delivers to them in Chat. Long text pasted into Chat usually counts as one file. Approximate (typical error <2%) in date-range mode. Null on aggregated rows where a distinct count cannot be computed.

      - `distinct_projects_created_count: number`

        Same measure as `chat_metrics.distinct_projects_created_count`, for activity recorded while members had Chat and Cowork unified turned on. Exact in date-range mode: a creation belongs to exactly one day, so the per-day counts never overlap and their sum over the window is the exact count of distinct creations in it.

      - `distinct_projects_used_count: number or null`

        Same measure as `chat_metrics.distinct_projects_used_count`, for activity recorded while members had Chat and Cowork unified turned on. Approximate (typical error <2%) in date-range mode. Null on aggregated rows where a distinct count cannot be computed.

      - `distinct_shared_artifacts_viewed_count: number or null`

        Always null: shared-artifact views are not currently measured.

      - `distinct_skills_used_count: number or null`

        Same measure as `chat_metrics.distinct_skills_used_count`, for activity recorded while members had Chat and Cowork unified turned on. Approximate (typical error <2%) in date-range mode. Null on aggregated rows where a distinct count cannot be computed.

      - `message_count: number`

        Number of chat messages sent while members had Chat and Cowork unified
        turned on. A chat can start counting as a Cowork session, for example when
        Claude runs code or edits a file in it. Later messages in that chat can then
        count in `sessions.message_count` instead of here. So don't compare this
        count directly with `chat_metrics.message_count`.

      - `shared_conversations_viewed_count: number`

        Same measure as `chat_metrics.shared_conversations_viewed_count`, for activity recorded while members had Chat and Cowork unified turned on.

      - `thinking_message_count: number`

        Number of chat messages that used extended thinking while members had
        Chat and Cowork unified turned on. It leaves out messages that count in
        `sessions.message_count`, and `sessions` has no thinking count.

    - `sessions: BetaAnalyticsChatCoworkUnifiedSessionsMetrics`

      Cowork session activity recorded while members had Chat and Cowork
      unified turned on.

      - `action_count: number`

        Same measure as `cowork_metrics.action_count`, for activity recorded while members had Chat and Cowork unified turned on.

      - `artifacts_created_count: number`

        Same measure as `cowork_metrics.artifacts_created_count`, for activity recorded while members had Chat and Cowork unified turned on. Exact in date-range mode: a creation belongs to exactly one day, so the per-day counts never overlap and their sum over the window is the exact count of distinct creations in it.

      - `connectors_used_count: number`

        Same measure as `cowork_metrics.connectors_used_count`, for activity recorded while members had Chat and Cowork unified turned on.

      - `dispatch_turn_count: number`

        Same measure as `cowork_metrics.dispatch_turn_count`, for activity recorded while members had Chat and Cowork unified turned on.

      - `distinct_connectors_used_count: number or null`

        Same measure as `cowork_metrics.distinct_connectors_used_count`, for activity recorded while members had Chat and Cowork unified turned on. Approximate (typical error <2%) in date-range mode. Null on aggregated rows where a distinct count cannot be computed.

      - `distinct_plugins_used_count: number or null`

        Same measure as `cowork_metrics.distinct_plugins_used_count`, for activity recorded while members had Chat and Cowork unified turned on. Approximate (typical error <2%) in date-range mode. Null on aggregated rows where a distinct count cannot be computed.

      - `distinct_session_count: number or null`

        Same measure as `cowork_metrics.distinct_session_count`, for activity recorded while members had Chat and Cowork unified turned on. Approximate (typical error <2%) in date-range mode. Null on aggregated rows where a distinct count cannot be computed.

      - `distinct_skills_used_count: number or null`

        Same measure as `cowork_metrics.distinct_skills_used_count`, for activity recorded while members had Chat and Cowork unified turned on. Approximate (typical error <2%) in date-range mode. Null on aggregated rows where a distinct count cannot be computed.

      - `edit_tool_count: number or null`

        Same measure as `cowork_metrics.edit_tool_count`, for activity recorded while members had Chat and Cowork unified turned on.

      - `file_edit_count: number or null`

        Same measure as `cowork_metrics.file_edit_count`, for activity recorded while members had Chat and Cowork unified turned on.

      - `message_count: number`

        Same measure as `cowork_metrics.message_count`, for activity recorded while members had Chat and Cowork unified turned on.

      - `multi_edit_tool_count: number or null`

        Same measure as `cowork_metrics.multi_edit_tool_count`, for activity recorded while members had Chat and Cowork unified turned on. Claude no longer has a multi-edit tool, so expect 0 when not null; each edit is now a separate Edit tool call, counted in `edit_tool_count` and `file_edit_count`.

      - `notebook_edit_tool_count: number or null`

        Same measure as `cowork_metrics.notebook_edit_tool_count`, for activity recorded while members had Chat and Cowork unified turned on.

      - `plugins_used_count: number or null`

        Same measure as `cowork_metrics.plugins_used_count`, for activity recorded while members had Chat and Cowork unified turned on.

      - `sessions_with_file_edits_count: number or null`

        Same measure as `cowork_metrics.sessions_with_file_edits_count`, for activity recorded while members had Chat and Cowork unified turned on. Approximate (typical error <2%) in date-range mode. Null on aggregated rows where a distinct count cannot be computed.

      - `skills_used_count: number`

        Same measure as `cowork_metrics.skills_used_count`, for activity recorded while members had Chat and Cowork unified turned on.

      - `write_tool_count: number or null`

        Same measure as `cowork_metrics.write_tool_count`, for activity recorded while members had Chat and Cowork unified turned on.

  - `claude_tag_metrics: optional BetaAnalyticsClaudeTagMetrics or null`

    Claude Tag activity in Slack by a user who has linked a Claude account. Activity by Slack users who have not linked an account appears only in the `/summaries` Claude Tag counts, so these rows do not add up to those counts. Omitted from the response on deployments that do not offer Claude Tag reporting.

    - `active_day_count: number or null`

      1 on a day the user was active in Claude Tag in Slack, otherwise 0. Summed over the window in date-range mode, so it is the number of active days; on grouped rows, the total of each member's active days. Null when Claude Tag data cannot be read for the request. Otherwise, 0 on a row filtered by project, and null on any other row when no covered day was measured.

    - `active_message_count: number or null`

      Number of the user's Slack messages that made them active: @-mentions, direct messages, group direct message asks, and thread posts Claude answered. Other messages are not counted. Null when Claude Tag data cannot be read for the request. Otherwise, 0 on a row filtered by project, and null on any other row when no covered day was measured.

  - `last_activity_date: optional string or null`

    Most recent UTC day (YYYY-MM-DD) on which the user had any counted activity, within the requested window: equal to the requested `date` in single-day mode, and to the latest active day from `starting_date` (inclusive) to `ending_date` (exclusive) in date-range rollup mode — never a day earlier than the window start. On filtered requests (`filter[]`) only days matching the filter count: with `filter[]=rbac_group_id:{id}` it is the last day the user was active while a member of that group, consistent with the row's other metrics. On grouped (`group_by[]`) rows it is the latest day any member of the group was active (the requested `date` in single-day mode). Omitted from the response while last-activity reporting is not enabled for this organization.

    format: date

  - `rbac_group_id: optional string or null`

    Tagged RBAC group identifier (`rbac_group_...`), matching the spend-limits API spelling. Present only when the request grouped by `rbac_group_id`.

  - `rbac_group_name: optional string or null`

    Resolved RBAC group display name, alongside `rbac_group_id` when name resolution is available. Null if the group has been deleted or its name could not be resolved; `rbac_group_id` remains the stable key.

### Beta Analytics User Actor

- `BetaAnalyticsUserActor object`

  - `type: "user_actor"`

    Actor type. Always `"user_actor"`.

  - `deleted: boolean`

    True when the account has been deleted, or when the user is no longer a member of the organization or its associated organizations (for example, their membership was removed or they were deprovisioned via your identity provider). `email_address` and `name` follow the rules described on those fields. The `user_id` is still populated for reconciliation.

  - `email_address: string or null`

    The user's email address, including for most users who are no longer members of the organization or its associated organizations. Null when the account has been deleted and for system-minted service accounts, which have no person's mailbox behind them (check `name`). Can also be withheld (null) for a user who is no longer a member.

  - `name: string or null`

    The user's full name. Null when the user has not set a name. Returns `"Deleted User"` when the account itself has been deleted, or when the user is no longer a member of the organization or its associated organizations and the organization has chosen to hide the names of removed users. Otherwise, the name stays populated for removed users, unless `email_address` is withheld. The name is then null too. Rows for system-minted service accounts render the service name (for example, `"Claude Security"`) or null.

  - `user_id: string`

    Tagged user ID.

### Beta Analytics User Group By

- `BetaAnalyticsUserGroupBy = "rbac_group_id"`

  A dimension to group user activity by.

## Analytics › Summaries

### Get Activity Summaries

**GET** `/v1/organizations/analytics/summaries`

Get organization-wide activity summaries for a date range.

Returns one entry per day from `starting_date` (inclusive) to `ending_date`
(exclusive) in `data`, the same `data` / `next_page` envelope as the other
analytics list endpoints; the series is currently returned in full, so
`next_page` is always null.
Data is typically available with a 1-day lag and may be revised by a few
percent over the following days: when `ending_date` is omitted it
defaults to the most recent available day + 1, so the last entry covers
the most recent available day. The series can be scoped to an RBAC group
via `filter[]=rbac_group_id:{id}`. Available to organizations on a Claude
Enterprise plan. Requires an API key with the `read:analytics` scope.

#### Query parameters

- `starting_date: string`

  UTC date in YYYY-MM-DD format. Start of the date range (inclusive). Data is typically available with a 1-day lag (varies by query; the error for a too-recent date names the latest available day) and may be revised by a few percent over the following days. No earlier than 2026-01-01.

  format: date

- `ending_date: optional string`

  UTC date in YYYY-MM-DD format. End of the date range (exclusive). Data is typically available with a 1-day lag, so this can be at most today — which is also the default when omitted, making the last entry cover the most recent available day. Data may be revised by a few percent over the following days. The range may span at most 366 days.

  format: date

- `"filter[]": optional array of string`

  Filters as `dimension:value`. Only `rbac_group_id` is supported (e.g. `filter[]=rbac_group_id:{id}`); repeat the param to OR across groups. Scopes the whole day series to members of the matching group(s), re-aggregated from member-level activity — org-wide seat/invite fields and the adoption rates derived from them are null on scoped rows. `rbac_group_id` accepts the tagged id (`rbac_group_...`, as emitted in responses and by the spend-limits API) or a bare group UUID, and matches users who held the group at any point during each UTC day (time-of-usage attribution). At most 100 entries.

  maxItems: 100

- `limit: optional number`

  Number of results per page (1-1000, default 100). The day series (at most 366 entries) is currently returned in full in a single page, so `limit` does not yet shorten it.

  minimum: 1, maximum: 1000

- `page: optional string`

  Opaque cursor from a previous response's `next_page` field. `next_page` is currently always null, so there is never a cursor to send.

#### Headers

- `"anthropic-version": optional string`

  The version of the Claude API you want to use.

  Read more about versioning and our version history [here](https://platform.claude.com/docs/en/api/versioning?sdk=http).

#### Returns

- `data: array of BetaAnalyticsSingleDayActivitySummary`

  One entry per day in the requested range, ascending by date.

  - `assigned_seat_count: number or null`

    Number of seats currently assigned to members. Null when the response is scoped to an RBAC group — seat assignment is org-wide and has no per-group analogue.

  - `cowork_daily_active_user_count: number`

    Number of users with Cowork activity on the requested day

  - `cowork_monthly_active_user_count: number`

    Number of users with Cowork activity in the 30-day rolling window

  - `cowork_weekly_active_user_count: number`

    Number of users with Cowork activity in the 7-day rolling window

  - `daily_active_user_count: number`

    Number of users with token consumption on the requested day

  - `daily_adoption_rate: number or null`

    Percentage of assigned seats with activity on the requested day (`DAU / assigned_seat_count * 100`). Null when the response is scoped to an RBAC group.

  - `ending_at: string`

    End of the aggregation period (exclusive), UTC midnight in RFC 3339 format (e.g. `2026-01-16T00:00:00Z`).

    format: date-time

  - `monthly_active_user_count: number`

    Number of users with token consumption in the 30-day rolling window

  - `monthly_adoption_rate: number or null`

    Percentage of assigned seats with activity in the 30-day rolling window (`MAU / assigned_seat_count * 100`). Null when the response is scoped to an RBAC group.

  - `pending_invite_count: number or null`

    Number of pending invitations to join the organization. Null when the response is scoped to an RBAC group.

  - `starting_at: string`

    Start of the aggregation period (inclusive), UTC midnight in RFC 3339 format (e.g. `2026-01-15T00:00:00Z`).

    format: date-time

  - `weekly_active_user_count: number`

    Number of users with token consumption in the 7-day rolling window

  - `weekly_adoption_rate: number or null`

    Percentage of assigned seats with activity in the 7-day rolling window (`WAU / assigned_seat_count * 100`). Null when the response is scoped to an RBAC group.

  - `chat_cowork_unified_daily_active_user_count: optional number or null`

    Number of users with activity in Chat and Cowork unified on the requested day. Omitted from the response where Chat and Cowork unified is not available.

  - `chat_cowork_unified_monthly_active_user_count: optional number or null`

    Number of users with activity in Chat and Cowork unified in the 28-day rolling window (30 days when the request filters by `rbac_group_id`). Omitted from the response where Chat and Cowork unified is not available.

  - `chat_cowork_unified_weekly_active_user_count: optional number or null`

    Number of users with activity in Chat and Cowork unified in the 7-day rolling window. Omitted from the response where Chat and Cowork unified is not available.

  - `chat_daily_active_user_count: optional number or null`

    Number of users with claude.ai (chat) activity on the requested day. Omitted from the response while the per-product breakdown is not enabled for this organization.

  - `chat_monthly_active_user_count: optional number or null`

    Number of users with claude.ai (chat) activity in the 30-day rolling window. Omitted from the response while the per-product breakdown is not enabled for this organization.

  - `chat_weekly_active_user_count: optional number or null`

    Number of users with claude.ai (chat) activity in the 7-day rolling window. Omitted from the response while the per-product breakdown is not enabled for this organization.

  - `claude_code_daily_active_user_count: optional number or null`

    Number of users with Claude Code activity on the requested day. Omitted from the response while the per-product breakdown is not enabled for this organization.

  - `claude_code_monthly_active_user_count: optional number or null`

    Number of users with Claude Code activity in the 30-day rolling window. Omitted from the response while the per-product breakdown is not enabled for this organization.

  - `claude_code_weekly_active_user_count: optional number or null`

    Number of users with Claude Code activity in the 7-day rolling window. Omitted from the response while the per-product breakdown is not enabled for this organization.

  - `claude_design_daily_active_user_count: optional number or null`

    Number of users with Claude Design activity on the requested day. Omitted from the response while the per-product breakdown is not enabled for this organization.

  - `claude_design_monthly_active_user_count: optional number or null`

    Number of users with Claude Design activity in the 30-day rolling window. Omitted from the response while the per-product breakdown is not enabled for this organization.

  - `claude_design_weekly_active_user_count: optional number or null`

    Number of users with Claude Design activity in the 7-day rolling window. Omitted from the response while the per-product breakdown is not enabled for this organization.

  - `claude_tag_daily_active_user_count: optional number or null`

    Number of Slack users active in Claude Tag on the requested day. Counts distinct Slack users, including users who have not linked a Claude account, so it can exceed `daily_active_user_count` and `assigned_seat_count`. Null on a day with no measured value, when Claude Tag data cannot be read for the request, and when the response is scoped to an RBAC group, because an unlinked user belongs to no group. Omitted from the response on deployments that do not offer Claude Tag reporting.

  - `claude_tag_monthly_active_user_count: optional number or null`

    Number of Slack users active in Claude Tag in the 28-day rolling window. Counts distinct Slack users, including users who have not linked a Claude account, so it can exceed `daily_active_user_count` and `assigned_seat_count`. Null on a day with no measured value, when Claude Tag data cannot be read for the request, and when the response is scoped to an RBAC group, because an unlinked user belongs to no group. Omitted from the response on deployments that do not offer Claude Tag reporting.

  - `claude_tag_weekly_active_user_count: optional number or null`

    Number of Slack users active in Claude Tag in the 7-day rolling window. Counts distinct Slack users, including users who have not linked a Claude account, so it can exceed `daily_active_user_count` and `assigned_seat_count`. Null on a day with no measured value, when Claude Tag data cannot be read for the request, and when the response is scoped to an RBAC group, because an unlinked user belongs to no group. Omitted from the response on deployments that do not offer Claude Tag reporting.

  - `office_agent_daily_active_user_count: optional number or null`

    Number of users with Claude in Office activity on the requested day. Omitted from the response while the per-product breakdown is not enabled for this organization.

  - `office_agent_monthly_active_user_count: optional number or null`

    Number of users with Claude in Office activity in the 30-day rolling window. Omitted from the response while the per-product breakdown is not enabled for this organization.

  - `office_agent_weekly_active_user_count: optional number or null`

    Number of users with Claude in Office activity in the 7-day rolling window. Omitted from the response while the per-product breakdown is not enabled for this organization.

  - `science_daily_active_user_count: optional number or null`

    Number of users with Claude Science activity on the requested day. Omitted from the response while the per-product breakdown is not enabled for this organization.

  - `science_entitled_user_count: optional number or null`

    Number of users with a Claude Science seat entitlement (per-seat RBAC) at the time of the daily snapshot. The funnel top; independent of the org-level Claude Science toggle. Null when the response is scoped to an RBAC group — entitlement is org-wide and has no per-group analogue. Omitted from the response while the per-product breakdown is not enabled for this organization.

  - `science_monthly_active_user_count: optional number or null`

    Number of users with Claude Science activity in the 30-day rolling window. Omitted from the response while the per-product breakdown is not enabled for this organization.

  - `science_weekly_active_user_count: optional number or null`

    Number of users with Claude Science activity in the 7-day rolling window. Omitted from the response while the per-product breakdown is not enabled for this organization.

- `next_page: string or null`

  Opaque cursor for the next page, or null if no more results. Currently always null: the day series is returned in full.

#### Example

```bash
curl -G https://api.anthropic.com/v1/organizations/analytics/summaries \
    -H 'anthropic-version: 2026-10-21' \
    -H "Authorization: Bearer $ANTHROPIC_API_KEY" \
    -d 'starting_date=2026-09-01'
```

##### Response (200)

```json
{
  "data": [
    {
      "assigned_seat_count": 0,
      "cowork_daily_active_user_count": 0,
      "cowork_monthly_active_user_count": 0,
      "cowork_weekly_active_user_count": 0,
      "daily_active_user_count": 0,
      "daily_adoption_rate": 0,
      "ending_at": "2019-12-27T18:11:19.117Z",
      "monthly_active_user_count": 0,
      "monthly_adoption_rate": 0,
      "pending_invite_count": 0,
      "starting_at": "2019-12-27T18:11:19.117Z",
      "weekly_active_user_count": 0,
      "weekly_adoption_rate": 0,
      "chat_cowork_unified_daily_active_user_count": 0,
      "chat_cowork_unified_monthly_active_user_count": 0,
      "chat_cowork_unified_weekly_active_user_count": 0,
      "chat_daily_active_user_count": 0,
      "chat_monthly_active_user_count": 0,
      "chat_weekly_active_user_count": 0,
      "claude_code_daily_active_user_count": 0,
      "claude_code_monthly_active_user_count": 0,
      "claude_code_weekly_active_user_count": 0,
      "claude_design_daily_active_user_count": 0,
      "claude_design_monthly_active_user_count": 0,
      "claude_design_weekly_active_user_count": 0,
      "claude_tag_daily_active_user_count": 0,
      "claude_tag_monthly_active_user_count": 0,
      "claude_tag_weekly_active_user_count": 0,
      "office_agent_daily_active_user_count": 0,
      "office_agent_monthly_active_user_count": 0,
      "office_agent_weekly_active_user_count": 0,
      "science_daily_active_user_count": 0,
      "science_entitled_user_count": 0,
      "science_monthly_active_user_count": 0,
      "science_weekly_active_user_count": 0
    }
  ],
  "next_page": "next_page"
}
```

## Analytics › Users

### List User Activity

**GET** `/v1/organizations/analytics/users`

Get per-user activity for a given day, with cursor-based pagination.

Returns activity metrics for each user in the organization, sorted by email
address. Use `group_by[]` for per-RBAC-group aggregates, or `filter[]` to
scope results to specific members, groups, or a chat project. Available
to organizations on a Claude Enterprise plan. Requires an API key with
the `read:analytics` scope.

#### Query parameters

- `date: optional string`

  UTC date in YYYY-MM-DD format. The day to get user activity for. Data is typically available with a 1-day lag (varies by query; the error for a too-recent date names the latest available day) and may be revised by a few percent over the following days. No earlier than 2026-01-01.

  format: date

- `ending_date: optional string`

  UTC date in YYYY-MM-DD format. End of the date range (exclusive); only valid with `starting_date`. Data is typically available with a 1-day lag (varies by query; the error for a too-recent date names the latest available day), so this can be at most today — which is also the default when omitted, resolved once when the first page is served and reused for the rest of the pagination sequence. At most 366 days after `starting_date`.

  format: date

- `"filter[]": optional array of string`

  Filters as `dimension:value`, e.g. `filter[]=rbac_group_id:{id}`. Repeat the param for OR within a dimension and across dimensions for AND. Supported dimensions on this endpoint: `project_id`, `rbac_group_id`, `user_id`. Value forms: `project_id` takes a tagged project id (`claude_proj_...`); `rbac_group_id` takes the tagged id (`rbac_group_...`, as emitted in responses and by the spend-limits API) or a bare group UUID, and matches users who held the group at any point during each covered UTC day (time-of-usage attribution); `user_id` takes a tagged user id (`user_...`), as emitted in responses. An unsupported dimension returns 400. At most 100 entries. A `project_id` filter limits each member's row to their claude.ai chat activity in that project and cannot be combined with `group_by[]` or an `rbac_group_id` filter. On these rows, every count in `chat_cowork_unified_metrics.sessions` is 0, because sessions are not measured per project. On any day a member sent a chat message in Chat and Cowork unified, all of that member's project activity for the day is counted in `chat_cowork_unified_metrics.chat` instead of `chat_metrics`.

  maxItems: 100

- `"group_by[]": optional array of BetaAnalyticsUserGroupBy`

  Dimensions to break results out by (e.g. `group_by[]=rbac_group_id`). Supported on this endpoint: `rbac_group_id`. Rows are already per-member, so the one supported grouping aggregates them per RBAC group instead. Grouped rows carry the requested dimension values as additional fields and paginate like ungrouped responses via `next_page`; an unsupported dimension returns 400. `rbac_group_id` attributes a user to every group they held at any point during each covered UTC day, so grouped rows are not an exclusive partition and can sum above org-level totals. At most 100 entries.

  maxItems: 100

- `limit: optional number`

  Number of results per page (1-1000, default 100).

  minimum: 1, maximum: 1000

- `order: optional BetaAnalyticsOrder`

  Sort direction: `asc` or `desc`. Defaults to `asc` for the endpoint's sort column and to `desc` when `order_by` names a metric (a top-N ranking). Applies to `order_by`, or to the endpoint's default sort field when `order_by` is omitted.

  - `"asc"`

  - `"desc"`

- `order_by: optional string`

  Sort field. Supported on this endpoint: `email_address`, `chat_cowork_unified_metrics.chat.message_count`, `chat_cowork_unified_metrics.sessions.action_count`, `chat_cowork_unified_metrics.sessions.artifacts_created_count`, `chat_cowork_unified_metrics.sessions.file_edit_count`, `chat_cowork_unified_metrics.sessions.message_count`, `chat_metrics.distinct_skills_used_count`, `chat_metrics.message_count`, `claude_code_metrics.core_metrics.artifacts_created_count`, `claude_code_metrics.core_metrics.commit_count`, `claude_code_metrics.core_metrics.distinct_session_count`, `claude_code_metrics.core_metrics.lines_of_code.added_count`, `claude_code_metrics.core_metrics.lines_of_code.removed_count`, `claude_code_metrics.core_metrics.pull_request_count`, `cowork_metrics.action_count`, `cowork_metrics.artifacts_created_count`, `cowork_metrics.distinct_connectors_used_count`, `cowork_metrics.distinct_plugins_used_count`, `cowork_metrics.distinct_session_count`, `cowork_metrics.file_edit_count`, `cowork_metrics.message_count`, `design_metrics.distinct_projects_used_count`, `design_metrics.distinct_session_count`, `design_metrics.message_count`, `last_activity_date`, `office_metrics.excel.distinct_session_count`, `office_metrics.excel.message_count`, `office_metrics.outlook.distinct_session_count`, `office_metrics.outlook.message_count`, `office_metrics.powerpoint.distinct_session_count`, `office_metrics.powerpoint.message_count`, `office_metrics.word.distinct_session_count`, `office_metrics.word.message_count`, `web_search_count`. An unsupported value returns 400. The default is `email_address`. Sending it, or `order` without `order_by`, returns 400 if the request also has `group_by[]`. `last_activity_date` can be used only with `starting_date`. The `chat_cowork_unified_metrics` values can be used only where Chat and Cowork unified is available. With a `project_id` filter, the only metrics supported are `chat_metrics.message_count`, `chat_cowork_unified_metrics.chat.message_count`, and `last_activity_date`.

- `page: optional string`

  Opaque cursor from a previous response's `next_page` field.

- `starting_date: optional string`

  UTC date in YYYY-MM-DD format. Start of a date range (inclusive). Enables rollup mode: one row per entity aggregated over the whole range — addable counters are summed across days, and a distinct count is never summed where summing could double-count (a field's range value is recomputed exactly over the window, approximate with typical error under 2%, null, or — for the creation-event counts, whose per-day values cannot overlap — a per-day sum that is itself exact; each field's own description says which). Use either `date` or `starting_date`, not both. Data is typically available with a 1-day lag (varies by query; the error for a too-recent date names the latest available day) and may be revised by a few percent over the following days. No earlier than 2026-01-01.

  format: date

#### Headers

- `"anthropic-version": optional string`

  The version of the Claude API you want to use.

  Read more about versioning and our version history [here](https://platform.claude.com/docs/en/api/versioning?sdk=http).

#### Returns

- `data: array of BetaAnalyticsUserActivity`

  - `chat_metrics: BetaAnalyticsChatMetrics`

    Claude.ai activity metrics for a single user on a given day.

    - `connectors_used_count: number`

      Number of MCP connector invocations.

    - `distinct_artifacts_created_count: number`

      Number of distinct artifacts created. Exact in date-range mode: a creation belongs to exactly one day, so the per-day counts never overlap and their sum over the window is the exact count of distinct creations in it.

    - `distinct_connectors_used_count: number or null`

      Distinct claude.ai connectors this user used. Excludes calls whose connector could not be identified and all calls from organizations with zero data retention. Approximate (typical error <2%) in date-range mode. Null on aggregated rows where a distinct count cannot be computed.

    - `distinct_conversation_count: number or null`

      Number of distinct conversations the user participated in. Approximate (typical error <2%) in date-range mode. Null on aggregated rows where a distinct count cannot be computed.

    - `distinct_files_uploaded_count: number or null`

      Number of distinct files linked to the user. This includes files they upload and images Claude's tools return while it works, but usually not files Claude delivers to them in Chat. An image or PDF uploaded to a chat while code execution and file creation is on often counts as two files. Long text pasted into Chat usually counts as one file. Approximate (typical error <2%) in date-range mode. Null on aggregated rows where a distinct count cannot be computed.

    - `distinct_projects_created_count: number`

      Number of distinct projects created. Exact in date-range mode: a creation belongs to exactly one day, so the per-day counts never overlap and their sum over the window is the exact count of distinct creations in it.

    - `distinct_projects_used_count: number or null`

      Number of distinct projects used. Approximate (typical error <2%) in date-range mode. Null on aggregated rows where a distinct count cannot be computed.

    - `distinct_shared_artifacts_viewed_count: number or null`

      Number of distinct shared artifacts the user viewed. Approximate (typical error <2%) in date-range mode. Null on aggregated rows where a distinct count cannot be computed.

    - `distinct_skills_used_count: number or null`

      Number of distinct skills used. Approximate (typical error <2%) in date-range mode. Null on aggregated rows where a distinct count cannot be computed.

    - `message_count: number`

      Number of messages sent

    - `shared_conversations_viewed_count: number`

      Number of times the user opened a shared conversation in a project

    - `thinking_message_count: number`

      Number of messages that used extended thinking

  - `claude_apps_tagged_request_count: number or null`

    Number of the user's requests to Claude models that ran under a tag, across all products. A request in a project counts if the project has a tag. Any other request counts if its chat or session has one. A recent day's count can still grow. Null if tags aren't available to the organization, the date range is over 31 days, rows are grouped, the request filters by `rbac_group_id` or `project_id`, or the counts can't be read.

  - `claude_code_metrics: BetaAnalyticsClaudeCodeMetrics`

    Claude Code activity metrics for a single user on a given day.

    - `core_metrics: BetaAnalyticsCoreCodeMetrics`

      Core Claude Code activity metrics for a single user on a given day.

      - `artifacts_created_count: number`

        Number of artifacts created in Claude Code sessions: an artifact counts once, on the day a session first saves it. Counted from 2026-08-17; 0 on earlier days. Exact in date-range mode: a creation belongs to exactly one day, so the per-day counts never overlap and their sum over the window is the exact count of distinct creations in it.

      - `commit_count: number`

        Number of commits made via Claude Code

      - `distinct_session_count: number or null`

        Number of distinct Claude Code sessions. On aggregated rows and in date-range mode: summed per-day distinct counts. A session essentially never spans a UTC day, so the sum is in practice the true distinct count.

      - `lines_of_code: BetaAnalyticsLinesOfCode`

        Lines of code added and removed via Claude Code.

        - `added_count: number`

          Lines of code added

        - `removed_count: number`

          Lines of code removed

      - `pull_request_count: number`

        Number of pull requests created via Claude Code

    - `tool_actions: BetaAnalyticsToolActions`

      Per-tool accepted/rejected counts for Claude Code file modification tools.

      - `edit_tool: BetaAnalyticsToolActionCounts`

        Accepted/rejected counts for a single Claude Code tool type.

        - `accepted_count: number`

          Number of tool proposals accepted

        - `rejected_count: number`

          Number of tool proposals rejected

      - `multi_edit_tool: BetaAnalyticsToolActionCounts`

        Accepted/rejected counts for a single Claude Code tool type.

      - `notebook_edit_tool: BetaAnalyticsToolActionCounts`

        Accepted/rejected counts for a single Claude Code tool type.

      - `write_tool: BetaAnalyticsToolActionCounts`

        Accepted/rejected counts for a single Claude Code tool type.

  - `connector_file_download_count: number or null`

    Number of completed connector file downloads by the user, into any product. File content that a connector takes or returns inside a tool call does not count, which leaves out the Google Drive, Gmail and Microsoft 365 connectors. A transfer on a day when the user had no other activity is not reported. Null if the organization has a customer-managed encryption key, on a row filtered by project, when no covered day was measured, and when the value cannot be read for the request. Counted from 2026-12-14; a date range that starts earlier covers only the days since.

  - `connector_file_upload_count: number or null`

    Number of completed connector file uploads by the user, from any product. File content that a connector takes or returns inside a tool call does not count, which leaves out the Google Drive, Gmail and Microsoft 365 connectors. A transfer on a day when the user had no other activity is not reported. Null if the organization has a customer-managed encryption key, on a row filtered by project, when no covered day was measured, and when the value cannot be read for the request. Counted from 2026-12-14; a date range that starts earlier covers only the days since.

  - `cowork_metrics: BetaAnalyticsCoworkMetrics`

    Cowork activity metrics for a single user on a given day.

    - `action_count: number`

      Number of tool actions completed in Cowork sessions

    - `artifacts_created_count: number`

      Number of artifacts created in Cowork sessions: an artifact counts once, on the day a session first saves it. Counted from 2026-08-17; 0 on earlier days. Exact in date-range mode: a creation belongs to exactly one day, so the per-day counts never overlap and their sum over the window is the exact count of distinct creations in it.

    - `connectors_used_count: number`

      Total number of connector invocations in Cowork sessions

    - `dispatch_turn_count: number`

      Number of Dispatch (background agent) turns completed

    - `distinct_connectors_used_count: number or null`

      Number of distinct connectors used in Cowork sessions. Approximate (typical error <2%) in date-range mode. Null on aggregated rows where a distinct count cannot be computed.

    - `distinct_plugins_used_count: number or null`

      Number of distinct plugins used in Cowork sessions. Null while Cowork plugin-use metrics are not enabled for this organization. Approximate (typical error <2%) in date-range mode. Null on aggregated rows where a distinct count cannot be computed.

    - `distinct_session_count: number or null`

      Number of distinct Cowork sessions. Approximate (typical error <2%) in date-range mode. Null on aggregated rows where a distinct count cannot be computed.

    - `distinct_skills_used_count: number or null`

      Number of distinct skills used in Cowork sessions. Approximate (typical error <2%) in date-range mode. Null on aggregated rows where a distinct count cannot be computed.

    - `edit_tool_count: number or null`

      Number of successful Edit tool calls in Cowork sessions. Null while the file-edit metrics are not enabled for this organization.

    - `file_edit_count: number or null`

      Number of successful file-edit tool calls (Edit, MultiEdit, Write, NotebookEdit) in Cowork sessions. Null, never 0, while the file-edit metrics are not enabled for this organization.

    - `message_count: number`

      Number of messages sent in Cowork sessions

    - `multi_edit_tool_count: number or null`

      Number of successful MultiEdit tool calls in Cowork sessions. Null while the file-edit metrics are not enabled for this organization.

    - `notebook_edit_tool_count: number or null`

      Number of successful NotebookEdit tool calls in Cowork sessions. Null while the file-edit metrics are not enabled for this organization.

    - `plugins_used_count: number or null`

      Total number of plugin invocations in Cowork sessions. Null while Cowork plugin-use metrics are not enabled for this organization.

    - `sessions_with_file_edits_count: number or null`

      Number of distinct Cowork sessions with at least one successful file-edit tool call. Null while the file-edit metrics are not enabled for this organization. Approximate (typical error <2%) in date-range mode. Null on aggregated rows where a distinct count cannot be computed.

    - `skills_used_count: number`

      Total number of skill invocations in Cowork sessions

    - `write_tool_count: number or null`

      Number of successful Write tool calls in Cowork sessions. Null while the file-edit metrics are not enabled for this organization.

  - `design_metrics: BetaAnalyticsDesignMetrics`

    Claude Design activity metrics for a single user on a given day.

    - `distinct_projects_created_count: number`

      Number of distinct Claude Design projects created. Exact in date-range mode: a creation belongs to exactly one day, so the per-day counts never overlap and their sum over the window is the exact count of distinct creations in it.

    - `distinct_projects_used_count: number or null`

      Number of distinct Claude Design projects the user worked in. Approximate (typical error <2%) in date-range mode. Null on aggregated rows where a distinct count cannot be computed.

    - `distinct_session_count: number or null`

      Number of distinct Claude Design sessions. Approximate (typical error <2%) in date-range mode. Null on aggregated rows where a distinct count cannot be computed.

    - `message_count: number`

      Number of messages sent in Claude Design sessions

  - `distinct_user_count: number or null`

    Number of distinct active users represented by this row. Only set for grouped rollups (`group_by[]`); null for per-user rows. In date-range mode, recomputed as an exact distinct count of the group's active members over the requested window, never a sum of per-day values.

  - `office_metrics: BetaAnalyticsOfficeMetrics`

    Office Agent activity metrics for a single user on a given day, broken out by Office product.

    - `excel: BetaAnalyticsOfficeProductMetrics`

      Office Agent activity metrics for a single user on a given day within one Office product.

      - `connectors_used_count: number`

        Number of MCP connector invocations

      - `distinct_connectors_used_count: number or null`

        Number of distinct MCP connectors used. Approximate (typical error <2%) in date-range mode. Null on aggregated rows where a distinct count cannot be computed.

      - `distinct_session_count: number or null`

        Number of distinct Office Agent sessions. Approximate (typical error <2%) in date-range mode. Null on aggregated rows where a distinct count cannot be computed.

      - `distinct_skills_used_count: number or null`

        Number of distinct skills used. Approximate (typical error <2%) in date-range mode. Null on aggregated rows where a distinct count cannot be computed.

      - `message_count: number`

        Number of messages sent

      - `skills_used_count: number`

        Number of skill invocations

    - `outlook: BetaAnalyticsOfficeProductMetrics`

      Office Agent activity metrics for a single user on a given day within one Office product.

    - `powerpoint: BetaAnalyticsOfficeProductMetrics`

      Office Agent activity metrics for a single user on a given day within one Office product.

    - `word: BetaAnalyticsOfficeProductMetrics`

      Office Agent activity metrics for a single user on a given day within one Office product.

  - `science_metrics: BetaAnalyticsScienceMetrics`

    Claude Science activity metrics for a single user on a given day.

    - `delegation_count: number`

      Number of delegations (handoffs to a specialized agent) in Claude Science sessions

    - `distinct_session_count: number or null`

      Number of distinct Claude Science sessions. Approximate (typical error <2%) in date-range mode. Null on aggregated rows where a distinct count cannot be computed.

    - `message_count: number`

      Number of messages sent in Claude Science sessions

    - `remote_compute_job_count: number`

      Number of remote compute jobs launched from Claude Science sessions

    - `skills_used_count: number`

      Total number of skill invocations in Claude Science sessions

  - `user: BetaAnalyticsUser or null`

    The user this row describes. Null on rows aggregated across users.

    - `type: "user"`

      Object type. Always `user`.

      default: user

    - `id: string`

      Tagged user identifier (e.g. `user_...`)

    - `email_address: string`

      Email address of the user

  - `web_search_count: number`

    Number of web searches performed

  - `chat_cowork_unified_metrics: optional BetaAnalyticsChatCoworkUnifiedMetrics or null`

    Activity recorded while the member had Chat and Cowork unified (Cowork's features inside claude.ai chat) turned on, split into `chat` (chat activity) and `sessions` (Cowork activity). Omitted from the response where Chat and Cowork unified is not available.

    - `chat: BetaAnalyticsChatCoworkUnifiedChatMetrics`

      Chat activity recorded while members had Chat and Cowork unified turned
      on.

      - `connectors_used_count: number`

        Same measure as `chat_metrics.connectors_used_count`, for activity recorded while members had Chat and Cowork unified turned on.

      - `distinct_artifacts_created_count: number`

        Same measure as `chat_metrics.distinct_artifacts_created_count`, for activity recorded while members had Chat and Cowork unified turned on. Exact in date-range mode: a creation belongs to exactly one day, so the per-day counts never overlap and their sum over the window is the exact count of distinct creations in it.

      - `distinct_connectors_used_count: number or null`

        Same measure as `chat_metrics.distinct_connectors_used_count`, for activity recorded while members had Chat and Cowork unified turned on. Approximate (typical error <2%) in date-range mode. Null on aggregated rows where a distinct count cannot be computed.

      - `distinct_conversation_count: number or null`

        Number of distinct chat conversations the user participated in while they had Chat and Cowork unified turned on. A chat can be left out on a day when all its messages count in `sessions.message_count`. Approximate (typical error <2%) in date-range mode. Null on aggregated rows where a distinct count cannot be computed.

      - `distinct_files_uploaded_count: number or null`

        Number of distinct files linked to the user while they had Chat and Cowork unified turned on, such as files they upload and images Claude's tools return while it works. Unlike `chat_metrics.distinct_files_uploaded_count`, it often includes files Claude delivers to them in Chat. Long text pasted into Chat usually counts as one file. Approximate (typical error <2%) in date-range mode. Null on aggregated rows where a distinct count cannot be computed.

      - `distinct_projects_created_count: number`

        Same measure as `chat_metrics.distinct_projects_created_count`, for activity recorded while members had Chat and Cowork unified turned on. Exact in date-range mode: a creation belongs to exactly one day, so the per-day counts never overlap and their sum over the window is the exact count of distinct creations in it.

      - `distinct_projects_used_count: number or null`

        Same measure as `chat_metrics.distinct_projects_used_count`, for activity recorded while members had Chat and Cowork unified turned on. Approximate (typical error <2%) in date-range mode. Null on aggregated rows where a distinct count cannot be computed.

      - `distinct_shared_artifacts_viewed_count: number or null`

        Always null: shared-artifact views are not currently measured.

      - `distinct_skills_used_count: number or null`

        Same measure as `chat_metrics.distinct_skills_used_count`, for activity recorded while members had Chat and Cowork unified turned on. Approximate (typical error <2%) in date-range mode. Null on aggregated rows where a distinct count cannot be computed.

      - `message_count: number`

        Number of chat messages sent while members had Chat and Cowork unified
        turned on. A chat can start counting as a Cowork session, for example when
        Claude runs code or edits a file in it. Later messages in that chat can then
        count in `sessions.message_count` instead of here. So don't compare this
        count directly with `chat_metrics.message_count`.

      - `shared_conversations_viewed_count: number`

        Same measure as `chat_metrics.shared_conversations_viewed_count`, for activity recorded while members had Chat and Cowork unified turned on.

      - `thinking_message_count: number`

        Number of chat messages that used extended thinking while members had
        Chat and Cowork unified turned on. It leaves out messages that count in
        `sessions.message_count`, and `sessions` has no thinking count.

    - `sessions: BetaAnalyticsChatCoworkUnifiedSessionsMetrics`

      Cowork session activity recorded while members had Chat and Cowork
      unified turned on.

      - `action_count: number`

        Same measure as `cowork_metrics.action_count`, for activity recorded while members had Chat and Cowork unified turned on.

      - `artifacts_created_count: number`

        Same measure as `cowork_metrics.artifacts_created_count`, for activity recorded while members had Chat and Cowork unified turned on. Exact in date-range mode: a creation belongs to exactly one day, so the per-day counts never overlap and their sum over the window is the exact count of distinct creations in it.

      - `connectors_used_count: number`

        Same measure as `cowork_metrics.connectors_used_count`, for activity recorded while members had Chat and Cowork unified turned on.

      - `dispatch_turn_count: number`

        Same measure as `cowork_metrics.dispatch_turn_count`, for activity recorded while members had Chat and Cowork unified turned on.

      - `distinct_connectors_used_count: number or null`

        Same measure as `cowork_metrics.distinct_connectors_used_count`, for activity recorded while members had Chat and Cowork unified turned on. Approximate (typical error <2%) in date-range mode. Null on aggregated rows where a distinct count cannot be computed.

      - `distinct_plugins_used_count: number or null`

        Same measure as `cowork_metrics.distinct_plugins_used_count`, for activity recorded while members had Chat and Cowork unified turned on. Approximate (typical error <2%) in date-range mode. Null on aggregated rows where a distinct count cannot be computed.

      - `distinct_session_count: number or null`

        Same measure as `cowork_metrics.distinct_session_count`, for activity recorded while members had Chat and Cowork unified turned on. Approximate (typical error <2%) in date-range mode. Null on aggregated rows where a distinct count cannot be computed.

      - `distinct_skills_used_count: number or null`

        Same measure as `cowork_metrics.distinct_skills_used_count`, for activity recorded while members had Chat and Cowork unified turned on. Approximate (typical error <2%) in date-range mode. Null on aggregated rows where a distinct count cannot be computed.

      - `edit_tool_count: number or null`

        Same measure as `cowork_metrics.edit_tool_count`, for activity recorded while members had Chat and Cowork unified turned on.

      - `file_edit_count: number or null`

        Same measure as `cowork_metrics.file_edit_count`, for activity recorded while members had Chat and Cowork unified turned on.

      - `message_count: number`

        Same measure as `cowork_metrics.message_count`, for activity recorded while members had Chat and Cowork unified turned on.

      - `multi_edit_tool_count: number or null`

        Same measure as `cowork_metrics.multi_edit_tool_count`, for activity recorded while members had Chat and Cowork unified turned on. Claude no longer has a multi-edit tool, so expect 0 when not null; each edit is now a separate Edit tool call, counted in `edit_tool_count` and `file_edit_count`.

      - `notebook_edit_tool_count: number or null`

        Same measure as `cowork_metrics.notebook_edit_tool_count`, for activity recorded while members had Chat and Cowork unified turned on.

      - `plugins_used_count: number or null`

        Same measure as `cowork_metrics.plugins_used_count`, for activity recorded while members had Chat and Cowork unified turned on.

      - `sessions_with_file_edits_count: number or null`

        Same measure as `cowork_metrics.sessions_with_file_edits_count`, for activity recorded while members had Chat and Cowork unified turned on. Approximate (typical error <2%) in date-range mode. Null on aggregated rows where a distinct count cannot be computed.

      - `skills_used_count: number`

        Same measure as `cowork_metrics.skills_used_count`, for activity recorded while members had Chat and Cowork unified turned on.

      - `write_tool_count: number or null`

        Same measure as `cowork_metrics.write_tool_count`, for activity recorded while members had Chat and Cowork unified turned on.

  - `claude_tag_metrics: optional BetaAnalyticsClaudeTagMetrics or null`

    Claude Tag activity in Slack by a user who has linked a Claude account. Activity by Slack users who have not linked an account appears only in the `/summaries` Claude Tag counts, so these rows do not add up to those counts. Omitted from the response on deployments that do not offer Claude Tag reporting.

    - `active_day_count: number or null`

      1 on a day the user was active in Claude Tag in Slack, otherwise 0. Summed over the window in date-range mode, so it is the number of active days; on grouped rows, the total of each member's active days. Null when Claude Tag data cannot be read for the request. Otherwise, 0 on a row filtered by project, and null on any other row when no covered day was measured.

    - `active_message_count: number or null`

      Number of the user's Slack messages that made them active: @-mentions, direct messages, group direct message asks, and thread posts Claude answered. Other messages are not counted. Null when Claude Tag data cannot be read for the request. Otherwise, 0 on a row filtered by project, and null on any other row when no covered day was measured.

  - `last_activity_date: optional string or null`

    Most recent UTC day (YYYY-MM-DD) on which the user had any counted activity, within the requested window: equal to the requested `date` in single-day mode, and to the latest active day from `starting_date` (inclusive) to `ending_date` (exclusive) in date-range rollup mode — never a day earlier than the window start. On filtered requests (`filter[]`) only days matching the filter count: with `filter[]=rbac_group_id:{id}` it is the last day the user was active while a member of that group, consistent with the row's other metrics. On grouped (`group_by[]`) rows it is the latest day any member of the group was active (the requested `date` in single-day mode). Omitted from the response while last-activity reporting is not enabled for this organization.

    format: date

  - `rbac_group_id: optional string or null`

    Tagged RBAC group identifier (`rbac_group_...`), matching the spend-limits API spelling. Present only when the request grouped by `rbac_group_id`.

  - `rbac_group_name: optional string or null`

    Resolved RBAC group display name, alongside `rbac_group_id` when name resolution is available. Null if the group has been deleted or its name could not be resolved; `rbac_group_id` remains the stable key.

- `next_page: string or null`

  Opaque cursor for the next page, or null if no more results

#### Example

```bash
curl https://api.anthropic.com/v1/organizations/analytics/users \
    -H 'anthropic-version: 2026-10-21' \
    -H "Authorization: Bearer $ANTHROPIC_API_KEY"
```

##### Response (200)

```json
{
  "data": [
    {
      "chat_metrics": {
        "connectors_used_count": 0,
        "distinct_artifacts_created_count": 0,
        "distinct_connectors_used_count": 0,
        "distinct_conversation_count": 0,
        "distinct_files_uploaded_count": 0,
        "distinct_projects_created_count": 0,
        "distinct_projects_used_count": 0,
        "distinct_shared_artifacts_viewed_count": 0,
        "distinct_skills_used_count": 0,
        "message_count": 0,
        "shared_conversations_viewed_count": 0,
        "thinking_message_count": 0
      },
      "claude_apps_tagged_request_count": 0,
      "claude_code_metrics": {
        "core_metrics": {
          "artifacts_created_count": 0,
          "commit_count": 0,
          "distinct_session_count": 0,
          "lines_of_code": {
            "added_count": 0,
            "removed_count": 0
          },
          "pull_request_count": 0
        },
        "tool_actions": {
          "edit_tool": {
            "accepted_count": 0,
            "rejected_count": 0
          },
          "multi_edit_tool": {
            "accepted_count": 0,
            "rejected_count": 0
          },
          "notebook_edit_tool": {
            "accepted_count": 0,
            "rejected_count": 0
          },
          "write_tool": {
            "accepted_count": 0,
            "rejected_count": 0
          }
        }
      },
      "connector_file_download_count": 0,
      "connector_file_upload_count": 0,
      "cowork_metrics": {
        "action_count": 0,
        "artifacts_created_count": 0,
        "connectors_used_count": 0,
        "dispatch_turn_count": 0,
        "distinct_connectors_used_count": 0,
        "distinct_plugins_used_count": 0,
        "distinct_session_count": 0,
        "distinct_skills_used_count": 0,
        "edit_tool_count": 0,
        "file_edit_count": 0,
        "message_count": 0,
        "multi_edit_tool_count": 0,
        "notebook_edit_tool_count": 0,
        "plugins_used_count": 0,
        "sessions_with_file_edits_count": 0,
        "skills_used_count": 0,
        "write_tool_count": 0
      },
      "design_metrics": {
        "distinct_projects_created_count": 0,
        "distinct_projects_used_count": 0,
        "distinct_session_count": 0,
        "message_count": 0
      },
      "distinct_user_count": 0,
      "office_metrics": {
        "excel": {
          "connectors_used_count": 0,
          "distinct_connectors_used_count": 0,
          "distinct_session_count": 0,
          "distinct_skills_used_count": 0,
          "message_count": 0,
          "skills_used_count": 0
        },
        "outlook": {
          "connectors_used_count": 0,
          "distinct_connectors_used_count": 0,
          "distinct_session_count": 0,
          "distinct_skills_used_count": 0,
          "message_count": 0,
          "skills_used_count": 0
        },
        "powerpoint": {
          "connectors_used_count": 0,
          "distinct_connectors_used_count": 0,
          "distinct_session_count": 0,
          "distinct_skills_used_count": 0,
          "message_count": 0,
          "skills_used_count": 0
        },
        "word": {
          "connectors_used_count": 0,
          "distinct_connectors_used_count": 0,
          "distinct_session_count": 0,
          "distinct_skills_used_count": 0,
          "message_count": 0,
          "skills_used_count": 0
        }
      },
      "science_metrics": {
        "delegation_count": 0,
        "distinct_session_count": 0,
        "message_count": 0,
        "remote_compute_job_count": 0,
        "skills_used_count": 0
      },
      "user": {
        "id": "id",
        "email_address": "email_address",
        "type": "user"
      },
      "web_search_count": 0,
      "chat_cowork_unified_metrics": {
        "chat": {
          "connectors_used_count": 0,
          "distinct_artifacts_created_count": 0,
          "distinct_connectors_used_count": 0,
          "distinct_conversation_count": 0,
          "distinct_files_uploaded_count": 0,
          "distinct_projects_created_count": 0,
          "distinct_projects_used_count": 0,
          "distinct_shared_artifacts_viewed_count": 0,
          "distinct_skills_used_count": 0,
          "message_count": 0,
          "shared_conversations_viewed_count": 0,
          "thinking_message_count": 0
        },
        "sessions": {
          "action_count": 0,
          "artifacts_created_count": 0,
          "connectors_used_count": 0,
          "dispatch_turn_count": 0,
          "distinct_connectors_used_count": 0,
          "distinct_plugins_used_count": 0,
          "distinct_session_count": 0,
          "distinct_skills_used_count": 0,
          "edit_tool_count": 0,
          "file_edit_count": 0,
          "message_count": 0,
          "multi_edit_tool_count": 0,
          "notebook_edit_tool_count": 0,
          "plugins_used_count": 0,
          "sessions_with_file_edits_count": 0,
          "skills_used_count": 0,
          "write_tool_count": 0
        }
      },
      "claude_tag_metrics": {
        "active_day_count": 0,
        "active_message_count": 0
      },
      "last_activity_date": "2019-12-27",
      "rbac_group_id": "rbac_group_id",
      "rbac_group_name": "rbac_group_name"
    }
  ],
  "next_page": "next_page"
}
```

## Analytics › Apps › Chat › Projects

### Get Chat Project Usage

**GET** `/v1/organizations/analytics/apps/chat/projects`

Get per-project activity for a given day, with cursor-based pagination.

Returns activity metrics for each project in the organization, sorted by
project ID. Use `group_by[]` to break projects out per member or per RBAC
group, and `filter[]` to scope results; the parameter descriptions list the
supported dimensions. Available to organizations on a Claude Enterprise
plan. Requires an API key with the `read:analytics` scope.

#### Query parameters

- `date: optional string`

  UTC date in YYYY-MM-DD format. The day to get project activity for. Data is typically available with a 1-day lag (varies by query; the error for a too-recent date names the latest available day) and may be revised by a few percent over the following days. No earlier than 2026-01-01.

  format: date

- `ending_date: optional string`

  UTC date in YYYY-MM-DD format. End of the date range (exclusive); only valid with `starting_date`. Data is typically available with a 1-day lag (varies by query; the error for a too-recent date names the latest available day), so this can be at most today — which is also the default when omitted, resolved once when the first page is served and reused for the rest of the pagination sequence. At most 366 days after `starting_date`.

  format: date

- `"filter[]": optional array of string`

  Filters as `dimension:value`, e.g. `filter[]=rbac_group_id:{id}`. Repeat the param for OR within a dimension and across dimensions for AND. Supported dimensions on this endpoint: `project_id`, `rbac_group_id`, `user_id`. Value forms: `project_id` takes a tagged project id (`claude_proj_...`); `rbac_group_id` takes the tagged id (`rbac_group_...`, as emitted in responses and by the spend-limits API) or a bare group UUID, and matches users who held the group at any point during each covered UTC day (time-of-usage attribution); `user_id` takes a tagged user id (`user_...`), as emitted in responses. An unsupported dimension returns 400. At most 100 entries.

  maxItems: 100

- `"group_by[]": optional array of BetaAnalyticsProjectGroupBy`

  Dimensions to break results out by (e.g. `group_by[]=user_id`). Supported on this endpoint: `rbac_group_id`, `user_id`. Grouped rows carry the requested dimension values as additional fields and paginate like ungrouped responses via `next_page`; an unsupported dimension returns 400. `rbac_group_id` attributes a user to every group they held at any point during each covered UTC day, so grouped rows are not an exclusive partition and can sum above org-level totals. At most 100 entries.

  maxItems: 100

  - `"rbac_group_id"`

  - `"user_id"`

- `limit: optional number`

  Number of results per page (1-1000, default 100).

  minimum: 1, maximum: 1000

- `order: optional BetaAnalyticsOrder`

  Sort direction: `asc` or `desc`. Defaults to `asc` for the endpoint's sort column and to `desc` when `order_by` names a metric (a top-N ranking). Applies to `order_by`, or to the endpoint's default sort field when `order_by` is omitted.

  - `"asc"`

  - `"desc"`

- `order_by: optional string`

  Sort field. Supported on this endpoint: `project_id`. An unsupported value returns 400. The default is `project_id`. Sending it, or `order` without `order_by`, returns 400 if the request also has `group_by[]` or a filter on `rbac_group_id` or `user_id`.

- `page: optional string`

  Opaque cursor from a previous response's `next_page` field.

- `starting_date: optional string`

  UTC date in YYYY-MM-DD format. Start of a date range (inclusive). Enables rollup mode: one row per entity aggregated over the whole range — addable counters are summed across days, and a distinct count is never summed where summing could double-count (a field's range value is recomputed exactly over the window, approximate with typical error under 2%, null, or — for the creation-event counts, whose per-day values cannot overlap — a per-day sum that is itself exact; each field's own description says which). Use either `date` or `starting_date`, not both. Data is typically available with a 1-day lag (varies by query; the error for a too-recent date names the latest available day) and may be revised by a few percent over the following days. No earlier than 2026-01-01.

  format: date

#### Headers

- `"anthropic-version": optional string`

  The version of the Claude API you want to use.

  Read more about versioning and our version history [here](https://platform.claude.com/docs/en/api/versioning?sdk=http).

#### Returns

- `data: array of BetaAnalyticsProjectActivity`

  - `created_at: string or null`

    Project creation timestamp in RFC 3339 format. Null if the project was deleted before attribution was recorded.

    format: date-time

  - `created_by: BetaAnalyticsUser or null`

    User who created the project. Null if the project was deleted before attribution was recorded, or if the creator's account no longer exists.

    - `type: "user"`

      Object type. Always `user`.

      default: user

    - `id: string`

      Tagged user identifier (e.g. `user_...`)

    - `email_address: string`

      Email address of the user

  - `distinct_conversation_count: number or null`

    Number of distinct conversations in the project. Null on aggregated rows where a distinct count cannot be computed.

  - `distinct_user_count: number`

    Number of distinct users who used the project on the requested day, or, in date-range mode, over the requested window — recomputed as an exact distinct count over the window, never a sum of per-day values.

  - `message_count: number`

    Number of messages sent in the project on the requested day

  - `project_id: string`

    Tagged project identifier (e.g. `claude_proj_...`)

  - `project_name: string`

    Name of the project

  - `rbac_group_id: optional string or null`

    Tagged RBAC group identifier (`rbac_group_...`), matching the spend-limits API spelling. Present only when the request grouped by `rbac_group_id`.

  - `rbac_group_name: optional string or null`

    Resolved RBAC group display name, alongside `rbac_group_id` when name resolution is available. Null if the group has been deleted or its name could not be resolved; `rbac_group_id` remains the stable key.

  - `user_id: optional string or null`

    Tagged user identifier (e.g. `user_...`). Present only when the request grouped by `user_id`.

- `next_page: string or null`

  Opaque cursor for the next page, or null if no more results

#### Example

```bash
curl https://api.anthropic.com/v1/organizations/analytics/apps/chat/projects \
    -H 'anthropic-version: 2026-10-21' \
    -H "Authorization: Bearer $ANTHROPIC_API_KEY"
```

##### Response (200)

```json
{
  "data": [
    {
      "created_at": "2019-12-27T18:11:19.117Z",
      "created_by": {
        "id": "id",
        "email_address": "email_address",
        "type": "user"
      },
      "distinct_conversation_count": 0,
      "distinct_user_count": 0,
      "message_count": 0,
      "project_id": "project_id",
      "project_name": "project_name",
      "rbac_group_id": "rbac_group_id",
      "rbac_group_name": "rbac_group_name",
      "user_id": "user_id"
    }
  ],
  "next_page": "next_page"
}
```

## Analytics › Projects

### Get Project Usage

**GET** `/v1/organizations/analytics/projects`

Get per-project activity for a given day, with cursor-based pagination.

Returns activity metrics for each project in the new projects experience,
sorted by project ID. Classic projects are reported by
`/apps/chat/projects` instead. Use `group_by[]` to break projects out per
member or per RBAC group, and `filter[]` to scope results; the parameter
descriptions list the supported dimensions. Available to organizations on
a Claude Enterprise plan. Requires an API key with the `read:analytics`
scope.

#### Query parameters

- `date: optional string`

  UTC date in YYYY-MM-DD format. The day to get project activity for. Data is typically available with a 1-day lag (varies by query; the error for a too-recent date names the latest available day) and may be revised by a few percent over the following days. No earlier than 2026-01-01.

  format: date

- `ending_date: optional string`

  UTC date in YYYY-MM-DD format. End of the date range (exclusive); only valid with `starting_date`. Data is typically available with a 1-day lag (varies by query; the error for a too-recent date names the latest available day), so this can be at most today — which is also the default when omitted, resolved once when the first page is served and reused for the rest of the pagination sequence. At most 366 days after `starting_date`.

  format: date

- `"filter[]": optional array of string`

  Filters as `dimension:value`, e.g. `filter[]=rbac_group_id:{id}`. Repeat the param for OR within a dimension and across dimensions for AND. Supported dimensions on this endpoint: `project_id`, `rbac_group_id`, `user_id`. Value forms: `project_id` takes a tagged project id (`chan_...`); `rbac_group_id` takes the tagged id (`rbac_group_...`, as emitted in responses and by the spend-limits API) or a bare group UUID, and matches users who held the group at any point during each covered UTC day (time-of-usage attribution); `user_id` takes a tagged user id (`user_...`), as emitted in responses. An unsupported dimension returns 400. At most 100 entries.

  maxItems: 100

- `"group_by[]": optional array of BetaAnalyticsSessionProjectGroupBy`

  Dimensions to break results out by (e.g. `group_by[]=user_id`). Supported on this endpoint: `rbac_group_id`, `user_id`. Grouped rows carry the requested dimension values as additional fields and paginate like ungrouped responses via `next_page`; an unsupported dimension returns 400. `rbac_group_id` attributes a user to every group they held at any point during each covered UTC day, so grouped rows are not an exclusive partition and can sum above org-level totals. At most 100 entries.

  maxItems: 100

  - `"rbac_group_id"`

  - `"user_id"`

- `limit: optional number`

  Number of results per page (1-1000, default 100).

  minimum: 1, maximum: 1000

- `order: optional BetaAnalyticsOrder`

  Sort direction: `asc` or `desc`. Defaults to `asc` for the endpoint's sort column and to `desc` when `order_by` names a metric (a top-N ranking). Applies to `order_by`, or to the endpoint's default sort field when `order_by` is omitted.

  - `"asc"`

  - `"desc"`

- `order_by: optional string`

  Sort field. Supported on this endpoint: `project_id`, `attributed_list_price`, `estimated_overage_spend`. An unsupported value returns 400. The default is `project_id`. Sending it, or `order` without `order_by`, returns 400 if the request also has `group_by[]` or a filter on `rbac_group_id` or `user_id`. `attributed_list_price` and `estimated_overage_spend` can be used only with `starting_date`.

- `page: optional string`

  Opaque cursor from a previous response's `next_page` field.

- `starting_date: optional string`

  UTC date in YYYY-MM-DD format. Start of a date range (inclusive). Enables rollup mode: one row per entity aggregated over the whole range — addable counters are summed across days, and a distinct count is never summed where summing could double-count (a field's range value is recomputed exactly over the window, approximate with typical error under 2%, null, or — for the creation-event counts, whose per-day values cannot overlap — a per-day sum that is itself exact; each field's own description says which). Use either `date` or `starting_date`, not both. Data is typically available with a 1-day lag (varies by query; the error for a too-recent date names the latest available day) and may be revised by a few percent over the following days. No earlier than 2026-01-01.

  format: date

#### Headers

- `"anthropic-version": optional string`

  The version of the Claude API you want to use.

  Read more about versioning and our version history [here](https://platform.claude.com/docs/en/api/versioning?sdk=http).

#### Returns

- `data: array of BetaAnalyticsSessionProjectActivity`

  - `attributed_list_price: string or null`

    List-price (rate-card) value of the requests sessions made in this project, as a decimal string in the minor unit of `currency`. Undiscounted, and it does not tie to billed spend. Null under the same conditions as `estimated_overage_spend`.

  - `created_at: string or null`

    Project creation timestamp in RFC 3339 format. Null if no creation was recorded.

    format: date-time

  - `created_by: BetaAnalyticsProjectCreatorActor or null`

    User who created the project. Null if no creation was recorded, or if the creator's account no longer exists.

    - `type: "user_actor"`

      Actor type. Always `user_actor`.

      default: user_actor

    - `email_address: string`

      Email address of the user

    - `user_id: string`

      Tagged user identifier (e.g. `user_...`)

  - `currency: string or null`

    Currency for this row's monetary fields (`estimated_overage_spend` and `attributed_list_price`), as an uppercase ISO-4217 code. Always "USD" when either amount is populated; null whenever both amounts are null.

  - `distinct_session_count: number or null`

    Number of sessions (the project chat or a thread) that made at least one request to Claude. A failed or cancelled request counts only if its list price is above zero. Null on aggregated rows where a distinct count cannot be computed.

  - `distinct_user_count: number`

    Number of distinct users with activity in the project on the requested day, or, in date-range mode, over the requested window — recomputed as an exact distinct count over the window, never a sum of per-day values. A user has activity if they sent a message, or if a session or routine they started made a request to Claude. A failed or cancelled request counts only if its list price is above zero.

  - `estimated_overage_spend: string or null`

    Estimated overage spend attributed to this project, as a decimal string in the minor unit of `currency` (cents for USD): an allocation of each member's daily post-discount, pre-credit metered overage spend on each product these sessions billed under, across that member's projects, in proportion to the list price of the requests their sessions made in each. Usage outside a project is not represented. An estimate, not a billing number. Null when spend reporting is not enabled for this organization or spend data is temporarily unavailable. Date-range rollup mode returns the window's sum.

  - `message_count: number`

    Number of messages users sent in the project on the requested day

  - `project_id: string`

    Tagged project identifier (e.g. `chan_...`)

  - `project_name: string or null`

    Name a member gave the project. Null when there is no name to show: the project has no name, is private, is deleted, or cannot be resolved.

  - `project_status: BetaAnalyticsSessionProjectStatus or null`

    State of the project now, not on the requested day. `active` or `archived`, or null when the project is deleted or cannot be resolved. More values may be added.

    - `"active"`

    - `"archived"`

  - `product: optional string or null`

    Product the project's usage bills under for its whole life, set when the project is created: `claude_code` or `chat_cowork_unified` (Chat and Cowork unified). Omitted when the product is not known. More values may be added. Not a `group_by[]` or `filter[]` dimension here.

  - `rbac_group_id: optional string or null`

    Tagged RBAC group identifier (`rbac_group_...`), matching the spend-limits API spelling. Present only when the request grouped by `rbac_group_id`.

  - `rbac_group_name: optional string or null`

    Resolved RBAC group display name, alongside `rbac_group_id` when name resolution is available. Null if the group has been deleted or its name could not be resolved; `rbac_group_id` remains the stable key.

  - `user_id: optional string or null`

    Tagged user identifier (e.g. `user_...`). Present only when the request grouped by `user_id`.

- `next_page: string or null`

  Opaque cursor for the next page, or null if no more results

#### Example

```bash
curl https://api.anthropic.com/v1/organizations/analytics/projects \
    -H 'anthropic-version: 2026-10-21' \
    -H "Authorization: Bearer $ANTHROPIC_API_KEY"
```

##### Response (200)

```json
{
  "data": [
    {
      "attributed_list_price": "attributed_list_price",
      "created_at": "2019-12-27T18:11:19.117Z",
      "created_by": {
        "email_address": "email_address",
        "type": "user_actor",
        "user_id": "user_id"
      },
      "currency": "currency",
      "distinct_session_count": 0,
      "distinct_user_count": 0,
      "estimated_overage_spend": "estimated_overage_spend",
      "message_count": 0,
      "project_id": "project_id",
      "project_name": "project_name",
      "project_status": "active",
      "product": "product",
      "rbac_group_id": "rbac_group_id",
      "rbac_group_name": "rbac_group_name",
      "user_id": "user_id"
    }
  ],
  "next_page": "next_page"
}
```

## Analytics › Connectors

### Get Connector Usage

**GET** `/v1/organizations/analytics/connectors`

Get per-connector usage for a given day, with cursor-based pagination.

Returns connector usage metrics for the organization, sorted by connector
name. Connector names are normalized from their various sources — for
example, "Atlassian MCP server" and "mcp-atlassian" both appear as
"atlassian". Use `group_by[]` to break usage out per member, per RBAC
group, or per product surface, and `filter[]` to scope results; the
parameter descriptions list the supported dimensions. Available to
organizations on a Claude Enterprise plan. Requires an API key with the
`read:analytics` scope.

#### Query parameters

- `date: optional string`

  UTC date in YYYY-MM-DD format. The day to get connector usage for. Data is typically available with a 1-day lag (varies by query; the error for a too-recent date names the latest available day) and may be revised by a few percent over the following days. No earlier than 2026-01-01.

  format: date

- `ending_date: optional string`

  UTC date in YYYY-MM-DD format. End of the date range (exclusive); only valid with `starting_date`. Data is typically available with a 1-day lag (varies by query; the error for a too-recent date names the latest available day), so this can be at most today — which is also the default when omitted, resolved once when the first page is served and reused for the rest of the pagination sequence. At most 366 days after `starting_date`.

  format: date

- `"filter[]": optional array of string`

  Filters as `dimension:value`, e.g. `filter[]=rbac_group_id:{id}`. Repeat the param for OR within a dimension and across dimensions for AND. Supported dimensions on this endpoint: `connector_name`, `product`, `rbac_group_id`, `user_id`. Value forms: `connector_name` matches case-insensitively, a display name such as 'GitHub MCP' also matches its normalized stored form ('github'), and for rows whose `connector_name` is an opaque connector id the connector's display name (`connector_display_name`) also matches; `product` is one of `chat_cowork_unified`, `chat`, `claude_code`, `cowork`, or `office_agent`; `rbac_group_id` takes the tagged id (`rbac_group_...`, as emitted in responses and by the spend-limits API) or a bare group UUID, and matches users who held the group at any point during each covered UTC day (time-of-usage attribution); `user_id` takes a tagged user id (`user_...`), as emitted in responses. An unsupported dimension returns 400. At most 100 entries. `chat_cowork_unified` is accepted as a `product` value only where Chat and Cowork unified is available.

  maxItems: 100

- `"group_by[]": optional array of BetaAnalyticsConnectorGroupBy`

  Dimensions to break results out by (e.g. `group_by[]=user_id`). Supported on this endpoint: `product`, `rbac_group_id`, `user_id`. Grouped rows carry the requested dimension values as additional fields and paginate like ungrouped responses via `next_page`; an unsupported dimension returns 400. `rbac_group_id` attributes a user to every group they held at any point during each covered UTC day, so grouped rows are not an exclusive partition and can sum above org-level totals. At most 100 entries.

  maxItems: 100

  - `"product"`

  - `"rbac_group_id"`

  - `"user_id"`

- `limit: optional number`

  Number of results per page (1-1000, default 100).

  minimum: 1, maximum: 1000

- `order: optional BetaAnalyticsOrder`

  Sort direction: `asc` or `desc`. Defaults to `asc` for the endpoint's sort column and to `desc` when `order_by` names a metric (a top-N ranking). Applies to `order_by`, or to the endpoint's default sort field when `order_by` is omitted.

  - `"asc"`

  - `"desc"`

- `order_by: optional string`

  Sort field. Supported on this endpoint: `connector_name`, `distinct_user_count`, `read_call_count`, `unclassified_call_count`, `write_call_count`. An unsupported value returns 400. The default is `connector_name`. Sending it, or `order` without `order_by`, returns 400 if the request also has `group_by[]` or a filter on `product`, `rbac_group_id`, or `user_id`. `read_call_count`, `write_call_count`, and `unclassified_call_count` return 400 when the requested dates include a day before 2026-05-29.

- `page: optional string`

  Opaque cursor from a previous response's `next_page` field.

- `starting_date: optional string`

  UTC date in YYYY-MM-DD format. Start of a date range (inclusive). Enables rollup mode: one row per entity aggregated over the whole range — addable counters are summed across days, and a distinct count is never summed where summing could double-count (a field's range value is recomputed exactly over the window, approximate with typical error under 2%, null, or — for the creation-event counts, whose per-day values cannot overlap — a per-day sum that is itself exact; each field's own description says which). Use either `date` or `starting_date`, not both. Data is typically available with a 1-day lag (varies by query; the error for a too-recent date names the latest available day) and may be revised by a few percent over the following days. No earlier than 2026-01-01.

  format: date

#### Headers

- `"anthropic-version": optional string`

  The version of the Claude API you want to use.

  Read more about versioning and our version history [here](https://platform.claude.com/docs/en/api/versioning?sdk=http).

#### Returns

- `data: array of BetaAnalyticsConnectorActivity`

  - `chat_metrics: BetaAnalyticsConnectorChatMetrics`

    Claude.ai activity metrics for a single connector on a given day.

    - `distinct_conversation_connector_used_count: number or null`

      Number of distinct conversations in which the connector was used. Approximate (typical error <2%) in date-range mode. Null on aggregated rows where a distinct count cannot be computed.

  - `claude_code_metrics: BetaAnalyticsConnectorClaudeCodeMetrics`

    Claude Code activity metrics for a single connector on a given day.

    - `distinct_session_connector_used_count: number or null`

      Number of distinct Claude Code sessions in which the connector was used. Approximate (typical error <2%) in date-range mode. Null on aggregated rows where a distinct count cannot be computed.

  - `connector_display_name: string or null`

    Human-readable display name for rows whose `connector_name` is an opaque connector id rather than a readable name, resolved at request time from the organization's connectors (including connectors that have since been removed). `connector_name` remains the row's stable key for sorting and pagination, and `filter[]=connector_name:{value}` also matches these rows by display name. Display names are not unique, and the same connector's claude.ai usage can appear under a separate row with a readable `connector_name`. Null when `connector_name` is already a readable name, when the id cannot be resolved to one of the organization's connectors, or when display-name resolution is not enabled for this organization.

  - `connector_name: string`

    Name of the connector. Some rows carry an opaque connector id here instead of a readable name; `connector_display_name` holds the resolved name for those rows.

  - `cowork_metrics: BetaAnalyticsConnectorCoworkMetrics`

    Cowork activity metrics for a single connector on a given day.

    - `distinct_session_connector_used_count: number or null`

      Number of distinct Cowork sessions in which the connector was used. Approximate (typical error <2%) in date-range mode. Null on aggregated rows where a distinct count cannot be computed.

  - `distinct_user_count: number`

    Number of distinct users who used the connector on the requested day, or, in date-range mode, over the requested window — recomputed as an exact distinct count over the window, never a sum of per-day values.

  - `individual_auth_distinct_user_count: number or null`

    Number of distinct users whose use of this connector on the requested day ran on their own individual credential, connected through their own consent flow. Companion bucket to `managed_auth_distinct_user_count`, which carries the measurement, attribution, and null rules. Users whose requests used no stored credential count in neither bucket.

  - `managed_auth_distinct_user_count: number or null`

    Number of distinct users whose use of this connector on the requested day ran on Enterprise Managed Auth (an organization-managed credential provisioned through the organization's identity provider), read from the token record each request used. Null, never 0, when managed-auth reporting is not enabled for the organization, the value cannot be attributed to the row, no credentialed requests and no managed-token mint events (a managed credential being provisioned for a user's use of the connector) were observed that day, or the day predates 2026-07-01, the first day the backing data exists (forward-only data, no backfill). When credentialed requests or mint events were observed and attributed, both managed-auth fields populate, reporting 0 for a bucket with no users; the two counts are independent, not a partition — a user whose requests that day used both kinds of credential counts in both. Mint events carry user but not surface attribution, so they count as observed auth activity on `user_id` and `rbac_group_id` cuts — attributed to the user the credential was provisioned for — but never on a cut that references `product` (group or filter). Date-range rollup mode (`starting_date`/`ending_date`) computes both fields exactly over the window — distinct users with at least one qualifying day — when the whole window starts on or after 2026-07-01, with the null-versus-0 and mint-event rules applying with the window in place of the day; a range starting earlier reports every managed-auth field as null, never a partial-window value.

  - `office_metrics: BetaAnalyticsConnectorOfficeMetrics`

    Office Agent activity metrics for a single connector on a given day, broken out by Office product.

    - `excel: BetaAnalyticsConnectorOfficeProductMetrics`

      Office Agent activity metrics for a single connector on a given day within one Office product.

      - `distinct_session_connector_used_count: number or null`

        Number of distinct Office Agent sessions in which the connector was used. Approximate (typical error <2%) in date-range mode. Null on aggregated rows where a distinct count cannot be computed.

    - `outlook: BetaAnalyticsConnectorOfficeProductMetrics`

      Office Agent activity metrics for a single connector on a given day within one Office product.

    - `powerpoint: BetaAnalyticsConnectorOfficeProductMetrics`

      Office Agent activity metrics for a single connector on a given day within one Office product.

    - `word: BetaAnalyticsConnectorOfficeProductMetrics`

      Office Agent activity metrics for a single connector on a given day within one Office product.

  - `read_call_count: number or null`

    Number of connector tool calls on the requested day whose trusted read-only annotation marked them read-only. Call count, not distinct users. Every call recorded on a classified surface lands in exactly one of `read_call_count`, `write_call_count`, or `unclassified_call_count`, so the three sum to the day's classified calls. Classification is forward-only per surface: claude.ai from 2026-06-01, Claude Code from 2026-05-30, Claude in Office from 2026-05-29, Cowork from 2026-06-02 (Cowork clients predating annotation forwarding land in `unclassified_call_count`). Null, never 0, when the value cannot be stated: the read/write split is not enabled for this organization, or the day predates 2026-05-29. For a date-range total, sum the per-day values, but treat a window that extends before 2026-05-29 as null rather than summing only its covered days — date-range rollup mode (`starting_date`/`ending_date`) applies both rules server-side.

  - `unclassified_call_count: number or null`

    Number of connector tool calls on the requested day with no trusted read-only annotation — the annotation is optional in the MCP spec and is discarded when connector access controls are active, so unclassified calls are common. This field shows how much of the day's classified activity the read/write split actually covers. Call count, not distinct users. One of the three call-classification buckets; see `read_call_count` for the per-surface data-start dates, null conditions, and date-range guidance.

  - `write_call_count: number or null`

    Number of connector tool calls on the requested day whose trusted read-only annotation marked them not read-only. Call count, not distinct users. One of the three call-classification buckets; see `read_call_count` for the per-surface data-start dates, null conditions, and date-range guidance.

  - `chat_cowork_unified_metrics: optional BetaAnalyticsConnectorChatCoworkUnifiedMetrics or null`

    Connector use recorded while members had Chat and Cowork unified (Cowork's features inside claude.ai chat) turned on, split into chat conversations and Cowork sessions. A count is null in date-range mode where it cannot be computed. Omitted from the response where Chat and Cowork unified is not available.

    - `chat: BetaAnalyticsConnectorChatCoworkUnifiedChatMetrics`

      A connector's use in chat conversations recorded while members had
      Chat and Cowork unified turned on.

      - `distinct_conversation_connector_used_count: number or null`

        Same measure as `chat_metrics.distinct_conversation_connector_used_count`, for activity recorded while members had Chat and Cowork unified turned on. Approximate (typical error <2%) in date-range mode. Null on aggregated rows where a distinct count cannot be computed.

    - `sessions: BetaAnalyticsConnectorChatCoworkUnifiedSessionsMetrics`

      A connector's use in Cowork sessions recorded while members had
      Chat and Cowork unified turned on.

      - `distinct_session_connector_used_count: number or null`

        Same measure as `cowork_metrics.distinct_session_connector_used_count`, for activity recorded while members had Chat and Cowork unified turned on. Approximate (typical error <2%) in date-range mode. Null on aggregated rows where a distinct count cannot be computed.

  - `product: optional string or null`

    Product that produced this row's activity: one of `chat`, `claude_code`, `cowork`, `office_agent`, or `chat_cowork_unified` (Chat and Cowork unified). These are the canonical Cost & Usage product names; an `office_agent` row's per-surface breakdown is in its `office_metrics`. On `/plugins` only `cowork`, `claude_code` and `chat_cowork_unified` occur (the only surfaces with plugin attribution); on `/artifacts` only `chat`, `claude_code`, `cowork` and `chat_cowork_unified` occur (the surfaces that create artifacts); `/apps/chat/projects` does not support the product dimension (a `product` entry in `group_by[]` or `filter[]` there is rejected). Present only when the request grouped by `product`.

  - `rbac_group_id: optional string or null`

    Tagged RBAC group identifier (`rbac_group_...`), matching the spend-limits API spelling. Present only when the request grouped by `rbac_group_id`.

  - `rbac_group_name: optional string or null`

    Resolved RBAC group display name, alongside `rbac_group_id` when name resolution is available. Null if the group has been deleted or its name could not be resolved; `rbac_group_id` remains the stable key.

  - `user_id: optional string or null`

    Tagged user identifier (e.g. `user_...`). Present only when the request grouped by `user_id`.

- `next_page: string or null`

  Opaque cursor for the next page, or null if no more results

#### Example

```bash
curl https://api.anthropic.com/v1/organizations/analytics/connectors \
    -H 'anthropic-version: 2026-10-21' \
    -H "Authorization: Bearer $ANTHROPIC_API_KEY"
```

##### Response (200)

```json
{
  "data": [
    {
      "chat_metrics": {
        "distinct_conversation_connector_used_count": 0
      },
      "claude_code_metrics": {
        "distinct_session_connector_used_count": 0
      },
      "connector_display_name": "connector_display_name",
      "connector_name": "connector_name",
      "cowork_metrics": {
        "distinct_session_connector_used_count": 0
      },
      "distinct_user_count": 0,
      "individual_auth_distinct_user_count": 0,
      "managed_auth_distinct_user_count": 0,
      "office_metrics": {
        "excel": {
          "distinct_session_connector_used_count": 0
        },
        "outlook": {
          "distinct_session_connector_used_count": 0
        },
        "powerpoint": {
          "distinct_session_connector_used_count": 0
        },
        "word": {
          "distinct_session_connector_used_count": 0
        }
      },
      "read_call_count": 0,
      "unclassified_call_count": 0,
      "write_call_count": 0,
      "chat_cowork_unified_metrics": {
        "chat": {
          "distinct_conversation_connector_used_count": 0
        },
        "sessions": {
          "distinct_session_connector_used_count": 0
        }
      },
      "product": "product",
      "rbac_group_id": "rbac_group_id",
      "rbac_group_name": "rbac_group_name",
      "user_id": "user_id"
    }
  ],
  "next_page": "next_page"
}
```

## Analytics › Plugins

### Get Plugin Usage

**GET** `/v1/organizations/analytics/plugins`

Get per-plugin install + invocation usage for a given day, with pagination.

Returns plugin usage metrics for the organization across Claude Code,
Cowork, and Chat and Cowork unified (Cowork's features inside claude.ai
chat), sorted by plugin name. The `plugin_name` value `third-party` is an
aggregate bucket, not a plugin: it collects plugin activity, from any
surface, for which the reporting client did not provide a plugin name — so
an organization's own plugins can contribute both to their own named rows
and to this bucket.

The `plugin_name` value `anthropic-skills` is usually not a plugin that
members installed. It collects use of skills that the Claude desktop app
adds to some of the Cowork and Claude Code sessions it runs, such as
Anthropic's built-in skills and skills enabled on a member's account.
Skills used in chat or in cloud sessions almost never add to this row. So
it can fall even when skill use does not, for example when work moves to
chat or cloud sessions after Chat and Cowork unified is turned on.

Skill use recorded without any plugin is in no `/plugins` row.
`third-party` does not collect it, because that row is for plugins whose
name was not provided. Outside those desktop sessions, this can include
skills enabled on a member's account. Use `/skills` to track skill use.

Use `group_by[]` to break usage out per member, per RBAC group, or per
product surface, and `filter[]` to scope results; the parameter
descriptions list the supported dimensions. Requires an API key with the
`read:analytics` scope. `starting_date` / `ending_date` select
range-rollup mode like `/skills`.

#### Query parameters

- `date: optional string`

  UTC date in YYYY-MM-DD format. The day to get plugin usage for. Data is typically available with a 1-day lag (varies by query; the error for a too-recent date names the latest available day) and may be revised by a few percent over the following days. No earlier than 2026-01-01.

  format: date

- `ending_date: optional string`

  UTC date in YYYY-MM-DD format. End of the date range (exclusive); only valid with `starting_date`. Data is typically available with a 1-day lag (varies by query; the error for a too-recent date names the latest available day), so this can be at most today — which is also the default when omitted, resolved once when the first page is served and reused for the rest of the pagination sequence. At most 366 days after `starting_date`.

  format: date

- `"filter[]": optional array of string`

  Filters as `dimension:value`, e.g. `filter[]=rbac_group_id:{id}`. Repeat the param for OR within a dimension and across dimensions for AND. Supported dimensions on this endpoint: `plugin_name`, `product`, `rbac_group_id`, `user_id`. Value forms: `plugin_name` matches case-insensitively; `product` is `chat_cowork_unified`, `claude_code`, or `cowork` (the only surfaces with plugin attribution); `rbac_group_id` takes the tagged id (`rbac_group_...`, as emitted in responses and by the spend-limits API) or a bare group UUID, and matches users who held the group at any point during each covered UTC day (time-of-usage attribution); `user_id` takes a tagged user id (`user_...`), as emitted in responses. An unsupported dimension returns 400. At most 100 entries. `chat_cowork_unified` is accepted as a `product` value only where Chat and Cowork unified is available.

  maxItems: 100

- `"group_by[]": optional array of BetaAnalyticsPluginGroupBy`

  Dimensions to break results out by (e.g. `group_by[]=user_id`). Supported on this endpoint: `product`, `rbac_group_id`, `user_id`. On this endpoint `product` takes the values `chat_cowork_unified`, `claude_code`, or `cowork` only (the surfaces with plugin attribution). Grouped rows carry the requested dimension values as additional fields and paginate like ungrouped responses via `next_page`; an unsupported dimension returns 400. `rbac_group_id` attributes a user to every group they held at any point during each covered UTC day, so grouped rows are not an exclusive partition and can sum above org-level totals. At most 100 entries.

  maxItems: 100

  - `"product"`

  - `"rbac_group_id"`

  - `"user_id"`

- `limit: optional number`

  Number of results per page (1-1000, default 100).

  minimum: 1, maximum: 1000

- `order: optional BetaAnalyticsOrder`

  Sort direction: `asc` or `desc`. Defaults to `asc` for the endpoint's sort column and to `desc` when `order_by` names a metric (a top-N ranking). Applies to `order_by`, or to the endpoint's default sort field when `order_by` is omitted.

  - `"asc"`

  - `"desc"`

- `order_by: optional string`

  Sort field. Supported on this endpoint: `plugin_name`, `distinct_user_count`, `install_count`, `invocation_count`. An unsupported value returns 400. The default is `plugin_name`. Sending it, or `order` without `order_by`, returns 400 if the request also has `group_by[]` or a filter on `product`, `rbac_group_id`, or `user_id`.

- `page: optional string`

  Opaque cursor from a previous response's `next_page` field.

- `starting_date: optional string`

  UTC date in YYYY-MM-DD format. Start of a date range (inclusive). Enables rollup mode: one row per entity aggregated over the whole range — addable counters are summed across days, and a distinct count is never summed where summing could double-count (a field's range value is recomputed exactly over the window, approximate with typical error under 2%, null, or — for the creation-event counts, whose per-day values cannot overlap — a per-day sum that is itself exact; each field's own description says which). Use either `date` or `starting_date`, not both. Data is typically available with a 1-day lag (varies by query; the error for a too-recent date names the latest available day) and may be revised by a few percent over the following days. No earlier than 2026-01-01.

  format: date

#### Headers

- `"anthropic-version": optional string`

  The version of the Claude API you want to use.

  Read more about versioning and our version history [here](https://platform.claude.com/docs/en/api/versioning?sdk=http).

#### Returns

- `data: array of BetaAnalyticsPluginActivity`

  - `claude_code_metrics: BetaAnalyticsPluginClaudeCodeMetrics`

    Claude Code activity metrics for a single plugin on a given day.

    - `distinct_session_plugin_used_count: number or null`

      Number of distinct Claude Code sessions in which the plugin was invoked. Null on aggregated rows where a distinct count cannot be computed.

  - `cowork_metrics: BetaAnalyticsPluginCoworkMetrics`

    Cowork activity metrics for a single plugin on a given day.

    - `distinct_session_plugin_used_count: number or null`

      Number of distinct Cowork sessions in which the plugin was invoked. Null on aggregated rows where a distinct count cannot be computed.

  - `distinct_user_count: number`

    Number of distinct users with recorded install or invocation activity for the plugin on the requested day (install-only users count), or, in date-range mode, over the requested window — recomputed as an exact distinct count over the window, never a sum of per-day values.

  - `install_count: number or null`

    Number of distinct users who installed the plugin on the requested day, or, in date-range mode, over the requested window — recomputed as an exact distinct count over the window, never a sum of per-day values.

  - `invocation_count: number`

    Number of plugin invocations on the requested day

  - `organization_plugin_id: string or null`

    ID of the organization's own plugin that matches this row, or null if there's no match or the ID is unknown. The Plugins API uses the same ID. Usage reported for this ID may include other plugins with the same name. A future API version will move this ID to `plugin_id`.

  - `plugin_id: string or null`

    Same as `qualified_plugin_name`. A future API version will return the plugin's ID here instead.

  - `plugin_name: string`

    Name of the plugin

  - `qualified_plugin_name: string or null`

    Plugin and marketplace name (e.g. `serena@claude-plugins-official`). Null if it isn't known.

  - `chat_cowork_unified_metrics: optional BetaAnalyticsPluginChatCoworkUnifiedMetrics or null`

    Plugin use recorded while members had Chat and Cowork unified (Cowork's features inside claude.ai chat) turned on. A count is null in date-range mode where it cannot be computed. Omitted from the response where Chat and Cowork unified is not available.

    - `distinct_session_plugin_used_count: number or null`

      Same measure as `cowork_metrics.distinct_session_plugin_used_count`, for activity recorded while members had Chat and Cowork unified turned on. Null on aggregated rows where a distinct count cannot be computed.

  - `product: optional string or null`

    Product that produced this row's activity: one of `chat`, `claude_code`, `cowork`, `office_agent`, or `chat_cowork_unified` (Chat and Cowork unified). These are the canonical Cost & Usage product names; an `office_agent` row's per-surface breakdown is in its `office_metrics`. On `/plugins` only `cowork`, `claude_code` and `chat_cowork_unified` occur (the only surfaces with plugin attribution); on `/artifacts` only `chat`, `claude_code`, `cowork` and `chat_cowork_unified` occur (the surfaces that create artifacts); `/apps/chat/projects` does not support the product dimension (a `product` entry in `group_by[]` or `filter[]` there is rejected). Present only when the request grouped by `product`.

  - `rbac_group_id: optional string or null`

    Tagged RBAC group identifier (`rbac_group_...`), matching the spend-limits API spelling. Present only when the request grouped by `rbac_group_id`.

  - `rbac_group_name: optional string or null`

    Resolved RBAC group display name, alongside `rbac_group_id` when name resolution is available. Null if the group has been deleted or its name could not be resolved; `rbac_group_id` remains the stable key.

  - `user_id: optional string or null`

    Tagged user identifier (e.g. `user_...`). Present only when the request grouped by `user_id`.

- `next_page: string or null`

  Opaque cursor for the next page, or null if no more results

#### Example

```bash
curl https://api.anthropic.com/v1/organizations/analytics/plugins \
    -H 'anthropic-version: 2026-10-21' \
    -H "Authorization: Bearer $ANTHROPIC_API_KEY"
```

##### Response (200)

```json
{
  "data": [
    {
      "claude_code_metrics": {
        "distinct_session_plugin_used_count": 0
      },
      "cowork_metrics": {
        "distinct_session_plugin_used_count": 0
      },
      "distinct_user_count": 0,
      "install_count": 0,
      "invocation_count": 0,
      "organization_plugin_id": "organization_plugin_id",
      "plugin_id": "plugin_id",
      "plugin_name": "plugin_name",
      "qualified_plugin_name": "qualified_plugin_name",
      "chat_cowork_unified_metrics": {
        "distinct_session_plugin_used_count": 0
      },
      "product": "product",
      "rbac_group_id": "rbac_group_id",
      "rbac_group_name": "rbac_group_name",
      "user_id": "user_id"
    }
  ],
  "next_page": "next_page"
}
```

## Analytics › Skills

### Get Skill Usage

**GET** `/v1/organizations/analytics/skills`

Get per-skill usage for a given day, with cursor-based pagination.

Returns skill usage metrics for the organization, sorted by skill name.
Use `group_by[]` to break usage out per member, per RBAC group, or per
product surface, and `filter[]` to scope results; the parameter
descriptions list the supported dimensions. Available to organizations
on a Claude Enterprise plan. Requires an API key with the
`read:analytics` scope.

#### Query parameters

- `date: optional string`

  UTC date in YYYY-MM-DD format. The day to get skill usage for. Data is typically available with a 1-day lag (varies by query; the error for a too-recent date names the latest available day) and may be revised by a few percent over the following days. No earlier than 2026-01-01.

  format: date

- `ending_date: optional string`

  UTC date in YYYY-MM-DD format. End of the date range (exclusive); only valid with `starting_date`. Data is typically available with a 1-day lag (varies by query; the error for a too-recent date names the latest available day), so this can be at most today — which is also the default when omitted, resolved once when the first page is served and reused for the rest of the pagination sequence. At most 366 days after `starting_date`.

  format: date

- `"filter[]": optional array of string`

  Filters as `dimension:value`, e.g. `filter[]=rbac_group_id:{id}`. Repeat the param for OR within a dimension and across dimensions for AND. Supported dimensions on this endpoint: `product`, `rbac_group_id`, `share_status`, `skill_name`, `user_id`. Value forms: `product` is one of `chat_cowork_unified`, `chat`, `claude_code`, `cowork`, or `office_agent`; `rbac_group_id` takes the tagged id (`rbac_group_...`, as emitted in responses and by the spend-limits API) or a bare group UUID, and matches users who held the group at any point during each covered UTC day (time-of-usage attribution); `share_status` is one of `organization`, `private`, or `public`; `skill_name` matches case-insensitively; `user_id` takes a tagged user id (`user_...`), as emitted in responses. An unsupported dimension returns 400. At most 100 entries. `chat_cowork_unified` is accepted as a `product` value only where Chat and Cowork unified is available.

  maxItems: 100

- `"group_by[]": optional array of BetaAnalyticsSkillGroupBy`

  Dimensions to break results out by (e.g. `group_by[]=user_id`). Supported on this endpoint: `product`, `rbac_group_id`, `user_id`. Grouped rows carry the requested dimension values as additional fields and paginate like ungrouped responses via `next_page`; an unsupported dimension returns 400. `rbac_group_id` attributes a user to every group they held at any point during each covered UTC day, so grouped rows are not an exclusive partition and can sum above org-level totals. At most 100 entries.

  maxItems: 100

  - `"product"`

  - `"rbac_group_id"`

  - `"user_id"`

- `limit: optional number`

  Number of results per page (1-1000, default 100).

  minimum: 1, maximum: 1000

- `order: optional BetaAnalyticsOrder`

  Sort direction: `asc` or `desc`. Defaults to `asc` for the endpoint's sort column and to `desc` when `order_by` names a metric (a top-N ranking). Applies to `order_by`, or to the endpoint's default sort field when `order_by` is omitted.

  - `"asc"`

  - `"desc"`

- `order_by: optional string`

  Sort field. Supported on this endpoint: `skill_name`, `attributed_list_price`, `distinct_user_count`, `estimated_overage_spend`, `invocation_count`. An unsupported value returns 400. The default is `skill_name`. Sending it, or `order` without `order_by`, returns 400 if the request also has `group_by[]` or a filter on `product`, `rbac_group_id`, or `user_id`.

- `page: optional string`

  Opaque cursor from a previous response's `next_page` field.

- `starting_date: optional string`

  UTC date in YYYY-MM-DD format. Start of a date range (inclusive). Enables rollup mode: one row per entity aggregated over the whole range — addable counters are summed across days, and a distinct count is never summed where summing could double-count (a field's range value is recomputed exactly over the window, approximate with typical error under 2%, null, or — for the creation-event counts, whose per-day values cannot overlap — a per-day sum that is itself exact; each field's own description says which). Use either `date` or `starting_date`, not both. Data is typically available with a 1-day lag (varies by query; the error for a too-recent date names the latest available day) and may be revised by a few percent over the following days. No earlier than 2026-01-01.

  format: date

#### Headers

- `"anthropic-version": optional string`

  The version of the Claude API you want to use.

  Read more about versioning and our version history [here](https://platform.claude.com/docs/en/api/versioning?sdk=http).

#### Returns

- `data: array of BetaAnalyticsSkillActivity`

  - `attributed_list_price: string or null`

    List-price (rate-card) value of the member requests attributed to this skill, as a decimal string in the minor unit of `currency` (cents for USD), from Claude Code, Cowork, and Office Agent request-level attribution — the value of requests that involved the skill, not the skill's incremental cost. Unlike `estimated_overage_spend` this reflects usage value regardless of how it was funded — seat-covered usage counts — but it is undiscounted and does not tie to billed spend or the organization's spend reporting. claude.ai chat usage carries no request-level attribution and contributes nothing: the field is null on `chat` product rows and on `office_agent` product cuts dated before 2026-06-18 (the Office Agent attribution data-start), and on ungrouped rows it covers the Claude Code + Cowork + Office Agent share only (null when no attributable usage exists). Also null under the same conditions as `estimated_overage_spend` (spend reporting not enabled for this organization, `office_agent` product cuts before the 2026-06-18 data-start). "0" means attributable usage existed but none was attributed to this skill. Addable across days: date-range rollup mode returns the window's sum. On `group_by[]` and `filter[]` shapes both amounts can total below the ungrouped value for the same skill over the same date or range: spend attributed to a member–skill pair with no counted usage on that day is excluded from those cuts.

  - `chat_metrics: BetaAnalyticsSkillChatMetrics`

    Claude.ai activity metrics for a single skill on a given day.

    - `distinct_conversation_skill_used_count: number or null`

      Number of distinct conversations in which the skill was used. A skill counts as used only when it is explicitly activated — the model (or the user, via the skill's slash command) invokes it, reading its instructions into context as part of that activation. Skills that are merely installed or listed as available, or whose content reaches the context without an activation (preloaded, hook-injected, or read as a plain file), are not counted. Approximate (typical error <2%) in date-range mode. Null on aggregated rows where a distinct count cannot be computed.

  - `claude_code_metrics: BetaAnalyticsSkillClaudeCodeMetrics`

    Claude Code activity metrics for a single skill on a given day.

    - `distinct_session_skill_used_count: number or null`

      Number of distinct Claude Code sessions in which the skill was used. A skill counts as used only when it is explicitly activated — the model (or the user, via the skill's slash command) invokes it, reading its instructions into context as part of that activation. Skills that are merely installed or listed as available, or whose content reaches the context without an activation (preloaded, hook-injected, or read as a plain file), are not counted. Approximate (typical error <2%) in date-range mode. Null on aggregated rows where a distinct count cannot be computed.

  - `cowork_metrics: BetaAnalyticsSkillCoworkMetrics`

    Cowork activity metrics for a single skill on a given day.

    - `distinct_session_skill_used_count: number or null`

      Number of distinct Cowork sessions in which the skill was used. A skill counts as used only when it is explicitly activated — the model (or the user, via the skill's slash command) invokes it, reading its instructions into context as part of that activation. Skills that are merely installed or listed as available, or whose content reaches the context without an activation (preloaded, hook-injected, or read as a plain file), are not counted. Approximate (typical error <2%) in date-range mode. Null on aggregated rows where a distinct count cannot be computed.

  - `currency: string or null`

    Currency for this row's monetary fields (`estimated_overage_spend` and `attributed_list_price`), as an uppercase ISO-4217 code. Always "USD" when either amount is populated; null whenever both amounts are null.

  - `distinct_user_count: number`

    Number of distinct users who used the skill on the requested day, or, in date-range mode, over the requested window — recomputed as an exact distinct count over the window, never a sum of per-day values. A skill counts as used only when it is explicitly activated — the model (or the user, via the skill's slash command) invokes it, reading its instructions into context as part of that activation. Skills that are merely installed or listed as available, or whose content reaches the context without an activation (preloaded, hook-injected, or read as a plain file), are not counted.

  - `enable_count: number or null`

    Distinct accounts that enabled this skill on the requested day (claude.ai only — the skill analog of plugin `install_count`). The count is org-wide: null when enable reporting is not enabled for this organization, or when the request scopes to `user_id` / `rbac_group_id` / `product` via `group_by[]` or `filter[]` (an org-wide count would be misleading on per-cut rows). A distinct count, not an event count: summing across days double-counts members who enable the skill on more than one day, so it is also null in date-range rollup mode (`starting_date`/`ending_date`).

  - `estimated_overage_spend: string or null`

    Estimated overage spend attributed to this skill, as a decimal string in the minor unit of `currency` (cents for USD; "1250" is $12.50, fractional cents possible) — an allocation of each member's daily post-discount, pre-credit metered overage spend (the same cost basis as the organization's spend reporting and the Cost & Usage API, so per-skill figures are directly comparable; spend with no skill attribution — including any member-day without skill invocations — is not represented, so skill rows sum to at most those totals) across the skills the member used. Overage only: usage covered by included seat allowances bills nothing and allocates $0 here — see `attributed_list_price` for the funding-independent usage-value companion. Claude Code, Cowork, and Office Agent spend use request-level skill attribution; claude.ai chat spend is approximated proportionally to skill-invoking messages. An estimate, not a billing number — and the cost of the requests/messages that involved the skill, not the skill's incremental cost (the same request would still have cost something without the skill active). "0" means no overage spend was attributed; null when spend reporting is not enabled for this organization, on `office_agent` product cuts dated before 2026-06-18 (the Office Agent attribution data-start). Addable across days: date-range rollup mode (`starting_date`/`ending_date`) returns the window's sum. With `group_by[]=user_id` each row carries the user's own attributed spend. On `group_by[]` and `filter[]` shapes both amounts can total below the ungrouped value for the same skill over the same date or range: spend attributed to a member–skill pair with no counted usage on that day is excluded from those cuts.

  - `invocation_count: number or null`

    Total number of times this skill was invoked on the requested day (the skill analog of plugin `invocation_count`). Unlike `distinct_user_count` — which answers '\# of users' — this is the true '# of uses'. A skill counts as used only when it is explicitly activated — the model (or the user, via the skill's slash command) invokes it, reading its instructions into context as part of that activation. Skills that are merely installed or listed as available, or whose content reaches the context without an activation (preloaded, hook-injected, or read as a plain file), are not counted. Null when invocation reporting is not enabled for this organization. Sum across a date range for total uses in the window — date-range rollup mode (`starting_date`/`ending_date`) returns this sum directly.

  - `office_metrics: BetaAnalyticsSkillOfficeMetrics`

    Office Agent activity metrics for a single skill on a given day, broken out by Office product.

    - `excel: BetaAnalyticsSkillOfficeProductMetrics`

      Office Agent activity metrics for a single skill on a given day within one Office product.

      - `distinct_session_skill_used_count: number or null`

        Number of distinct Office Agent sessions in which the skill was used. A skill counts as used only when it is explicitly activated — the model (or the user, via the skill's slash command) invokes it, reading its instructions into context as part of that activation. Skills that are merely installed or listed as available, or whose content reaches the context without an activation (preloaded, hook-injected, or read as a plain file), are not counted. Approximate (typical error <2%) in date-range mode. Null on aggregated rows where a distinct count cannot be computed.

    - `outlook: BetaAnalyticsSkillOfficeProductMetrics`

      Office Agent activity metrics for a single skill on a given day within one Office product.

    - `powerpoint: BetaAnalyticsSkillOfficeProductMetrics`

      Office Agent activity metrics for a single skill on a given day within one Office product.

    - `word: BetaAnalyticsSkillOfficeProductMetrics`

      Office Agent activity metrics for a single skill on a given day within one Office product.

  - `plugin_id: string or null`

    ID of the plugin that the skill came from, as the Plugins API returns it. Null if that isn't known, and for Anthropic's plugins.

  - `share_status: "organization" or "private" or "public" or null`

    Skill share status (claude.ai only): one of `private`, `organization`, or `public`. Null for skills used only in Claude Code or Office (no per-skill share-status concept) and when share-status reporting is not yet available for the organization. Filterable via `filter[]=share_status:{value}`.

    - `"organization"`

    - `"private"`

    - `"public"`

  - `skill_display_name: string or null`

    Human-readable display name for rows whose `skill_name` is an opaque skill id (user/organization skill types and plugin-delivered skills, whose user-defined names usage reports generally withhold). Organization-shared skills and skills delivered by the organization's own plugins (its plugin marketplaces and its library) resolve; plugin skill names are shown without their 'plugin:' prefix. The literal 'unknown' bucket row gets a fixed 'Unknown skill' label. For a member's own skill (private or personal-plugin) it is null, except when the skill's owner used it from Claude Code or Cowork in the requested period: then it shows the name that client reported at the time. Apart from that, the names of members' own skills are not disclosed to analytics-key holders. Also null for Anthropic-provided plugin skills (not resolved), for an organization skill or plugin whose name can no longer be found (for example, one since deleted), when `skill_name` is already a display name, or when display-name resolution is not enabled for this organization.

  - `skill_name: string`

    Name of the skill

  - `chat_cowork_unified_metrics: optional BetaAnalyticsSkillChatCoworkUnifiedMetrics or null`

    Skill use recorded while members had Chat and Cowork unified (Cowork's features inside claude.ai chat) turned on, split into chat conversations and Cowork sessions. A count is null in date-range mode where it cannot be computed. Omitted from the response where Chat and Cowork unified is not available.

    - `chat: BetaAnalyticsSkillChatCoworkUnifiedChatMetrics`

      A skill's use in chat conversations recorded while members had
      Chat and Cowork unified turned on.

      - `distinct_conversation_skill_used_count: number or null`

        Same measure as `chat_metrics.distinct_conversation_skill_used_count`, for activity recorded while members had Chat and Cowork unified turned on. Approximate (typical error <2%) in date-range mode. Null on aggregated rows where a distinct count cannot be computed.

    - `sessions: BetaAnalyticsSkillChatCoworkUnifiedSessionsMetrics`

      A skill's use in Cowork sessions recorded while members had Chat
      and Cowork unified turned on.

      - `distinct_session_skill_used_count: number or null`

        Same measure as `cowork_metrics.distinct_session_skill_used_count`, for activity recorded while members had Chat and Cowork unified turned on. Approximate (typical error <2%) in date-range mode. Null on aggregated rows where a distinct count cannot be computed.

  - `product: optional string or null`

    Product that produced this row's activity: one of `chat`, `claude_code`, `cowork`, `office_agent`, or `chat_cowork_unified` (Chat and Cowork unified). These are the canonical Cost & Usage product names; an `office_agent` row's per-surface breakdown is in its `office_metrics`. On `/plugins` only `cowork`, `claude_code` and `chat_cowork_unified` occur (the only surfaces with plugin attribution); on `/artifacts` only `chat`, `claude_code`, `cowork` and `chat_cowork_unified` occur (the surfaces that create artifacts); `/apps/chat/projects` does not support the product dimension (a `product` entry in `group_by[]` or `filter[]` there is rejected). Present only when the request grouped by `product`.

  - `rbac_group_id: optional string or null`

    Tagged RBAC group identifier (`rbac_group_...`), matching the spend-limits API spelling. Present only when the request grouped by `rbac_group_id`.

  - `rbac_group_name: optional string or null`

    Resolved RBAC group display name, alongside `rbac_group_id` when name resolution is available. Null if the group has been deleted or its name could not be resolved; `rbac_group_id` remains the stable key.

  - `user_id: optional string or null`

    Tagged user identifier (e.g. `user_...`). Present only when the request grouped by `user_id`.

- `next_page: string or null`

  Opaque cursor for the next page, or null if no more results

#### Example

```bash
curl https://api.anthropic.com/v1/organizations/analytics/skills \
    -H 'anthropic-version: 2026-10-21' \
    -H "Authorization: Bearer $ANTHROPIC_API_KEY"
```

##### Response (200)

```json
{
  "data": [
    {
      "attributed_list_price": "attributed_list_price",
      "chat_metrics": {
        "distinct_conversation_skill_used_count": 0
      },
      "claude_code_metrics": {
        "distinct_session_skill_used_count": 0
      },
      "cowork_metrics": {
        "distinct_session_skill_used_count": 0
      },
      "currency": "currency",
      "distinct_user_count": 0,
      "enable_count": 0,
      "estimated_overage_spend": "estimated_overage_spend",
      "invocation_count": 0,
      "office_metrics": {
        "excel": {
          "distinct_session_skill_used_count": 0
        },
        "outlook": {
          "distinct_session_skill_used_count": 0
        },
        "powerpoint": {
          "distinct_session_skill_used_count": 0
        },
        "word": {
          "distinct_session_skill_used_count": 0
        }
      },
      "plugin_id": "plugin_id",
      "share_status": "organization",
      "skill_display_name": "skill_display_name",
      "skill_name": "skill_name",
      "chat_cowork_unified_metrics": {
        "chat": {
          "distinct_conversation_skill_used_count": 0
        },
        "sessions": {
          "distinct_session_skill_used_count": 0
        }
      },
      "product": "product",
      "rbac_group_id": "rbac_group_id",
      "rbac_group_name": "rbac_group_name",
      "user_id": "user_id"
    }
  ],
  "next_page": "next_page"
}
```

## Analytics › Artifacts

### Get Artifact Activity

**GET** `/v1/organizations/analytics/artifacts`

Get artifact-creation activity for a given day, broken out by MIME type.

Returns the full (`artifact_type`, `is_shared`) cube for the organization;
`next_page` is null except for grouped queries, which paginate. The cube
can be broken out per product, per member, or per RBAC group via
`group_by[]`, and scoped via `filter[]`. Requires an API key with the
`read:analytics` scope.

#### Query parameters

- `date: string`

  UTC date in YYYY-MM-DD format. The day to get artifact activity for. Data is typically available with a 1-day lag (varies by query; the error for a too-recent date names the latest available day) and may be revised by a few percent over the following days. No earlier than 2026-01-01.

  format: date

- `"filter[]": optional array of string`

  Filters as `dimension:value`, e.g. `filter[]=rbac_group_id:{id}`. Repeat the param for OR within a dimension and across dimensions for AND. Supported dimensions on this endpoint: `artifact_type`, `is_shared`, `product`, `rbac_group_id`, `user_id`. Value forms: `artifact_type` is a canonical artifact MIME type (e.g. `text/markdown`) or `other`; `is_shared` is `true` or `false`; `product` is `chat_cowork_unified`, `chat`, `claude_code`, or `cowork` (the surfaces that create artifacts); `rbac_group_id` takes the tagged id (`rbac_group_...`, as emitted in responses and by the spend-limits API) or a bare group UUID, and matches users who held the group at any point during each covered UTC day (time-of-usage attribution); `user_id` takes a tagged user id (`user_...`), as emitted in responses. An unsupported dimension returns 400. At most 100 entries. `chat_cowork_unified` is accepted as a `product` value only where Chat and Cowork unified is available.

  maxItems: 100

- `"group_by[]": optional array of BetaAnalyticsArtifactGroupBy`

  Dimensions to break results out by: `product`, `user_id` and/or `rbac_group_id`. The ungrouped artifact-type cube is finite and returned in full; grouped queries multiply the cube and paginate via `next_page`. `product` takes the values `chat_cowork_unified`, `chat`, `claude_code`, or `cowork` (the surfaces that create artifacts). `rbac_group_id` attributes a user to every group they held at any point during the requested UTC day, so grouped rows are not an exclusive partition. At most 100 entries.

  maxItems: 100

  - `"product"`

  - `"rbac_group_id"`

  - `"user_id"`

- `limit: optional number`

  Maximum rows to return (1-1000, default 100). The ungrouped artifact-type cube is finite and returned in full; `limit` is the page size only when `group_by[]` multiplies the cube.

  minimum: 1, maximum: 1000

- `page: optional string`

  Opaque cursor from a previous response's `next_page` field. Only valid with `group_by[]` — the ungrouped cube is never paginated.

#### Headers

- `"anthropic-version": optional string`

  The version of the Claude API you want to use.

  Read more about versioning and our version history [here](https://platform.claude.com/docs/en/api/versioning?sdk=http).

#### Returns

- `data: array of BetaAnalyticsArtifactActivity`

  - `artifact_type: string`

    Canonical artifact MIME type (e.g. `text/markdown`, `application/vnd.ant.react`, `image/svg+xml`), or `other`. Claude Code and Cowork artifacts report as `text/html`.

  - `artifacts_created_count: number`

    Number of artifacts created in this bucket on the requested day

  - `distinct_user_count: number`

    Number of distinct users who created artifacts in this bucket on the requested day

  - `is_shared: boolean`

    Whether the artifacts in this bucket have ever been shared (a Claude Code / Cowork artifact is shared once anyone beyond its creator may open it: named members, the whole organization, or anyone with the link).

  - `published_artifacts_created_count: number`

    Number of those artifacts that have been published (for Claude Code / Cowork artifacts: open to anyone with the link); never exceeds `artifacts_created_count`

  - `product: optional string or null`

    Product that produced this row's activity: one of `chat`, `claude_code`, `cowork`, `office_agent`, or `chat_cowork_unified` (Chat and Cowork unified). These are the canonical Cost & Usage product names; an `office_agent` row's per-surface breakdown is in its `office_metrics`. On `/plugins` only `cowork`, `claude_code` and `chat_cowork_unified` occur (the only surfaces with plugin attribution); on `/artifacts` only `chat`, `claude_code`, `cowork` and `chat_cowork_unified` occur (the surfaces that create artifacts); `/apps/chat/projects` does not support the product dimension (a `product` entry in `group_by[]` or `filter[]` there is rejected). Present only when the request grouped by `product`.

  - `rbac_group_id: optional string or null`

    Tagged RBAC group identifier (`rbac_group_...`), matching the spend-limits API spelling. Present only when the request grouped by `rbac_group_id`.

  - `rbac_group_name: optional string or null`

    Resolved RBAC group display name, alongside `rbac_group_id` when name resolution is available. Null if the group has been deleted or its name could not be resolved; `rbac_group_id` remains the stable key.

  - `user_id: optional string or null`

    Tagged user identifier (e.g. `user_...`). Present only when the request grouped by `user_id`.

- `next_page: string or null`

  Cursor for the next page of a grouped query; always null for the ungrouped artifact-type cube, which is returned in full.

#### Example

```bash
curl -G https://api.anthropic.com/v1/organizations/analytics/artifacts \
    -H 'anthropic-version: 2026-10-21' \
    -H "Authorization: Bearer $ANTHROPIC_API_KEY" \
    -d 'date=2026-09-01'
```

##### Response (200)

```json
{
  "data": [
    {
      "artifact_type": "artifact_type",
      "artifacts_created_count": 0,
      "distinct_user_count": 0,
      "is_shared": true,
      "published_artifacts_created_count": 0,
      "product": "product",
      "rbac_group_id": "rbac_group_id",
      "rbac_group_name": "rbac_group_name",
      "user_id": "user_id"
    }
  ],
  "next_page": "next_page"
}
```

## Analytics › Usage

### Get Token Usage By Dimension

**GET** `/v1/organizations/analytics/usage`

Get token usage across a date range, broken out by dimension.

Returns one row per combination of the requested `group_by[]`
dimensions (and time bucket, when `time_bucket_width` is set) that has
usage in the range, ranked by the `order_by` metric or ordered by time
bucket; every combination is returned across pages. With no `group_by[]`
and no `time_bucket_width`, a single row aggregates the whole range.
Includes all usage, whether or not it is attributable to a seat user.
Requires an API key with the `read:analytics` scope, or an Admin API key.
This endpoint is in beta and is not available to organizations with HIPAA
readiness enabled: their API requests return a 400 error. A parent
organization's report across its child organizations leaves out the child
organizations that have HIPAA readiness enabled. If the parent has child
organizations and all of them have HIPAA readiness enabled, the request
returns a 400 error.

#### Query parameters

- `starting_at: string`

  Start of range, inclusive. RFC 3339 tz-aware. Must be no earlier than 2026-01-01T00:00:00Z and, on the first page, on a UTC day no more than 456 days before the current UTC day.

  format: date-time

- `"actor_ids[]": optional array of string`

  Filter to usage attributed to specific identities, by tagged ID: a `user_...`, `svac_...` (service account), or `apikey_...` ID. An `apikey_` entry matches only usage attributed to the key itself, not usage on that key attributed to a user or service account (use `api_key_ids[]` for every request a key authenticated). Federated identities have no tagged ID; select them with `actor_types[]`. Use `group_by[]=actor` to break out per-identity values.

  maxItems: 100

- `"actor_types[]": optional array of BetaAnalyticsActorType`

  Filter to usage attributed to specific kinds of identity. Use `group_by[]=actor_type` to break out per-kind values.

  maxItems: 100

  - `"api_actor"`

  - `"federated_actor"`

  - `"service_account_actor"`

  - `"user_actor"`

- `"agent_ids[]": optional array of string`

  Filter to usage incurred by sessions of specific Claude Managed Agents agents. Use `group_by[]=agent_id` to break out per-agent values.

  maxItems: 100

- `"api_key_ids[]": optional array of string`

  Filter to usage authenticated by specific API keys, by tagged API key ID (`apikey_...`), whichever identity the usage is attributed to. Include an empty entry (`api_key_ids[]=`) to also match usage that no API key authenticated. Use `group_by[]=api_key_id` to break out per-key values; usage without a key has a null `api_key_id`.

  maxItems: 100

- `"claude_project_ids[]": optional array of string`

  Filter to usage in specific claude.ai Projects, by Project ID (for example `claude_proj_...` or `chan_...`), matched exactly. Usage outside a Project never matches. Use `group_by[]=claude_project_id` to break out per-Project values.

  maxItems: 100

- `"claude_tag_categories[]": optional array of BetaAnalyticsClaudeTagCategory`

  Filter to Claude Tag (Claude in Slack) usage in specific spend categories. Usage with no category never matches. Use `group_by[]=claude_tag_category` to break out per-category values.

  maxItems: 100

  - `"dm"`

  - `"engaged"`

  - `"monitoring"`

  - `"proactive"`

  - `"scheduled"`

- `"claude_tag_user_ids[]": optional array of string`

  Filter to Claude Tag (Claude in Slack) usage attributed to specific Slack users, by Slack user ID (for example `U0123ABCDEF`), not claude.ai user ID. Usage that is not Claude Tag, and Claude Tag usage not attributed to a single user, never matches. Use `group_by[]=claude_tag_user_id` to break out per-user values.

  maxItems: 100

- `"context_windows[]": optional array of BetaAnalyticsContextWindow`

  Filter to specific context-window pricing tiers. Use `group_by[]=context_window` to break out per-tier values.

  maxItems: 100

  - `"0-200k"`

  - `"200k-1M"`

- `"deployment_ids[]": optional array of string`

  Filter to usage incurred by Claude Managed Agents sessions that specific deployments started. Use `group_by[]=deployment_id` to break out per-deployment values.

  maxItems: 100

- `ending_at: optional string`

  End of range, exclusive. Required when `time_bucket_width` is set. Without `time_bucket_width`, defaults to the earlier of now and `starting_at` + 31 days. The range may span at most 31 days. With `claude_project_id` or a tag in `group_by[]`, the limit can be lower and `ending_at` can be required: see the `claude_project_id` row field and `group_by[]`. A `starting_at` or `ending_at` in the last second of a minute, such as 23:59:59, counts as the start of the next minute.

  format: date-time

- `"environment_ids[]": optional array of string`

  Filter to usage incurred by Claude Managed Agents sessions that ran in specific environments. Use `group_by[]=environment_id` to break out per-environment values.

  maxItems: 100

- `exclude_deleted_users: optional boolean`

  If true, omit rows whose `actor` is a `user_actor` with `deleted: true`. Requires `group_by[]=actor`. Rows for other actor types, and rows whose `actor` is null, are always kept. A page may contain fewer than `limit` rows; use `has_more` and `next_page` to paginate as usual.

  default: false

- `"group_by[]": optional array of BetaAnalyticsUsageGroupBy or string`

  Dimensions to break usage out by (at most 5): one row per combination of their values with usage in the range (and per time bucket, when `time_bucket_width` is set), every combination returned across pages rather than a capped top set. When omitted, a single row aggregates the whole range. Also takes up to 5 claude.ai Project tags, as `tags.claude_project[<key>]`, such as `tags.claude_project[cost_code]`; these don't count toward the 5 dimensions. `tags.claude_apps[<key>]` tags work the same way, and the two kinds share the limit of 5. A `tags.claude_apps[<key>]` tag shows the chat or session's value for usage with no `claude_project_id`, and otherwise the Project's value. If the Project has no value for the key, it's null. A value set on a chat or session while it's in that Project may or may not count. With `time_bucket_width` "1h" or "1m", `group_by[]` takes only 1 tag. Grouping by a tag has the date-range limits given on the `claude_project_id` row field, and cannot be combined with `group_by[]=rbac_group_id` or the `rbac_group_ids[]` filter. For those date-range limits, one `tags.claude_apps[<key>]` key counts as grouping by Project. Beside `claude_project_id`, it needs daily buckets or none. Beside a Project tag or another `tags.claude_apps[<key>]` key, it counts as another dimension for those limits, though not toward the 5 dimensions. For a parent organization's API key, or where the organization can't use these tags, a request that groups by one gets a 400.

  maxItems: 100

  - `BetaAnalyticsUsageGroupBy = "actor" or "actor_type" or "agent_id" or 18 more`

    - `"actor"`

    - `"actor_type"`

    - `"agent_id"`

    - `"api_key_id"`

    - `"claude_project_id"`

    - `"claude_tag_category"`

    - `"claude_tag_user_id"`

    - `"context_window"`

    - `"deployment_id"`

    - `"environment_id"`

    - `"inference_geo"`

    - `"model"`

    - `"organization_id"`

    - `"product"`

    - `"rbac_group_id"`

    - `"service_tier"`

    - `"session_id"`

    - `"slack_channel_id"`

    - `"speed"`

    - `"user_profile_id"`

    - `"workspace_id"`

  - `string`

- `"inference_geos[]": optional array of BetaAnalyticsInferenceGeoFilter`

  Filter to specific inference regions. `not_available` matches rows where the region is unset. Use `group_by[]=inference_geo` to break out per-region values.

  maxItems: 100

  - `"global"`

  - `"not_available"`

  - `"us"`

- `limit: optional number`

  Number of rows per page (1-1000, default 20). `cost_type`/`token_type` fan-out rows (cost endpoint only) do not count toward this limit, so `data` can exceed it.

  default: 20, minimum: 1, maximum: 1000

- `"models[]": optional array of string`

  Models to include. Defaults to all models. Use `group_by[]=model` to break out per-model values.

  maxItems: 100

- `order: optional BetaAnalyticsUsageCostSortOrder`

  Sort direction of the `order_by` metric, or of the time buckets when `order_by` is `time` and `time_bucket_width` is set. Defaults to `desc`.

  - `"asc"`

  - `"desc"`

- `order_by: optional BetaAnalyticsUsageOrderBy`

  Row order. A metric ranks rows by that metric in the `order` direction. `time` orders rows by time bucket in the `order` direction (newest first by default) and, within a bucket, by `total_tokens`, highest first. `time` takes effect only with `time_bucket_width`; without it, `time` is the same as `total_tokens`. Defaults to `total_tokens`.

  - `"output_tokens"`

  - `"requests"`

  - `"time"`

  - `"total_tokens"`

  - `"uncached_input_tokens"`

- `"organization_ids[]": optional array of string`

  Filter a parent organization's report to specific child organizations, by organization UUID or `org_` ID; an ID that is not one of its child organizations matches nothing. The report leaves out child organizations with HIPAA readiness enabled, and naming one returns a 400 error. Requires an API key created at the parent organization level. Use `group_by[]=organization_id` to break out per-organization values.

  maxItems: 100

- `page: optional string`

  Opaque cursor from a previous response's `next_page` field.

- `"products[]": optional array of BetaAnalyticsUsageCostProductFilter`

  Product surfaces to include. Defaults to all products.

  maxItems: 100

  - `"chat"`

  - `"chat_cowork_unified"`

  - `"claude_code"`

  - `"claude_console"`

  - `"claude_design"`

  - `"claude_in_chrome"`

  - `"claude_meetings"`

  - `"claude_tag"`

  - `"cowork"`

  - `"managed_agents_api"`

  - `"message_batches_api"`

  - `"messages_api"`

  - `"office_agent"`

  - `"science"`

- `"rbac_group_ids[]": optional array of string`

  Filter to usage attributed to specific RBAC groups. Accepts tagged RBAC group IDs (`rbac_group_...`) or bare group UUIDs. A row matches when the user belonged to any of the listed groups on the (UTC) day the usage occurred; usage with no group attribution never matches.

  maxItems: 100

- `"service_tiers[]": optional array of BetaAnalyticsServiceTier`

  Filter to specific service tiers. Use `group_by[]=service_tier` to break out per-tier values.

  maxItems: 100

  - `"batch"`

  - `"flex"`

  - `"flex_discount"`

  - `"priority"`

  - `"priority_on_demand"`

  - `"standard"`

- `"session_ids[]": optional array of string`

  Filter to usage incurred by specific Claude Managed Agents sessions, by tagged session ID (`sesn_...`). Use `group_by[]=session_id` to break out per-session values.

  maxItems: 100

- `"slack_channel_ids[]": optional array of string`

  Filter to usage originating from specific Slack channels. Use `group_by[]=slack_channel_id` to break out per-channel values.

  maxItems: 100

- `"speeds[]": optional array of BetaAnalyticsSpeed`

  Filter to fast or standard inference mode. Use `group_by[]=speed` to break out per-mode values.

  maxItems: 100

  - `"fast"`

  - `"standard"`

- `tags: optional object`

  Filters by tag value. `tags[claude_project][cost_code][]=CC4410` matches the tags of the claude.ai Project the usage ran in. `tags[claude_apps][cost_code][]=CC4410` matches the value that `tags.claude_apps[cost_code]` shows in `group_by[]`. Values for one key combine with OR, and different keys combine with AND. An empty value matches usage with no value for that key. A request may hold at most 20 values across all keys. A filter's keys and values are part of the URL, so they can appear in request logs. For a parent organization's API key, or where the organization can't use these tags, a request with this filter gets a 400.

  - `claude_apps: optional map[array of string]`

  - `claude_project: optional map[array of string]`

- `time_bucket_width: optional BetaAnalyticsTimeBucketWidth`

  Time-bucket granularity. When set, rows are returned per time bucket (one per bucket and dimension combination with usage) and each row's `starting_at` and `ending_at` are that bucket's bounds; the time bucket counts toward `limit`. `ending_at` is required when `time_bucket_width` is set, and with `time_bucket_width="1m"` the range may span at most 24 hours, or 6 hours when `group_by[]` has `claude_project_id` or a tag. When omitted, each row aggregates the requested range with `starting_at` and `ending_at` each rounded down to the hour.

  - `"1d"`

  - `"1h"`

  - `"1m"`

- `"user_profile_ids[]": optional array of string`

  Filter to usage attributed to specific user profiles, by tagged user profile ID (`uprof_...`). Use `group_by[]=user_profile_id` to break out per-profile values.

  maxItems: 100

- `"workspace_ids[]": optional array of string`

  Filter to usage in specific workspaces, by tagged workspace ID (`wrkspc_...`). Use `group_by[]=workspace_id` to break out per-workspace values.

  maxItems: 100

#### Headers

- `"anthropic-version": optional string`

  The version of the Claude API you want to use.

  Read more about versioning and our version history [here](https://platform.claude.com/docs/en/api/versioning?sdk=http).

- `"anthropic-beta": array of AnthropicBeta`

  This endpoint is in beta: requests must send `analytics-usage-cost-2026-08-24` in this header.

  - `string`

  - `"computer-use-2024-10-22"`

  - `"computer-use-2025-01-24"`

  - `"output-128k-2025-02-19"`

  - `"mcp-client-2025-04-04"`

  - `"mcp-client-2025-11-20"`

  - `"dev-full-thinking-2025-05-14"`

  - `"interleaved-thinking-2025-05-14"`

  - `"code-execution-2025-05-22"`

  - `"context-1m-2025-08-07"`

  - `"context-management-2025-06-27"`

  - `"model-context-window-exceeded-2025-08-26"`

  - `"fast-mode-2026-02-01"`

  - `"output-300k-2026-03-24"`

  - `"user-profiles-2026-03-24"`

  - `"user-profiles-2026-08-18"`

  - `"user-profiles-2026-09-04"`

  - `"advisor-tool-2026-03-01"`

  - `"managed-agents-2026-04-01"`

  - `"dreaming-2026-04-21"`

  - `"thinking-token-count-2026-05-13"`

  - `"server-side-fallback-2026-06-01"`

  - `"server-side-fallback-2026-07-01"`

  - `"fallback-credit-2026-06-01"`

  - `"fallback-credit-2026-07-01"`

  - `"agent-memory-2026-07-22"`

  - `"mid-conversation-tool-changes-2026-07-01"`

  - `"compact-2026-01-12"`

  - `"computer-use-2025-11-24"`

  - `"mcp-tunnels-2026-06-22"`

  - `"structured-outputs-2025-11-13"`

  - `"task-budgets-2026-03-13"`

  - `"thinking-display-updates-2026-08-18"`

  - `"mid-conversation-output-config-2026-07-01"`

  - `"thinking-binding-controls-2026-08-01"`

  - `"mid-conversation-system-clear-at-2026-08-21"`

  - `"compact-2026-09-04"`

  - `"inline-tools-2026-09-15"`

  - `"mcp-client-2026-09-15"`

  - `"ce-plugins-2026-09-01"`

  - `"spend-limit-reads-2026-09-26"`

  - `"telemetry-destinations-2026-08-11"`

  - `"webhooks-2026-10-07"`

  - `"admin-user-sign-out-2026-10-08"`

  - `"message-threads-2026-08-12"`

  - `"analytics-usage-cost-2026-08-24"`

  - `"experimental-claude-tag-2026-10-21"`

  - `"admin-ip-allowlist-2026-10-22"`

  - `"ce-claude-code-managed-settings-2026-10-06"`

  - `"ce-connectors-2026-09-16"`

  - `"ce-project-tags-2026-10-09"`

  - `"efs-2026-10-01"`

  - `"google-managed-data-controls-2026-09-01"`

  - `"mcp-client-2026-11-21"`

  - `"platform-efs-attestation-2026-11-05"`

  - `"resumption-2026-10-08"`

  - `"thinking-display-titles-2026-12-01"`

  - `"user-profiles-billing-2026-10-01"`

#### Returns

- `data: array of BetaAnalyticsUsageItem`

  Rows for this page, in the order set by `order_by` and `order`: one per combination of the `group_by[]` dimensions (and per time bucket, when `time_bucket_width` is set) with usage or cost in the range, or a single row when neither is set. Rows split out by `cost_type` or `token_type` (cost endpoint only) stay adjacent and are ranked as one unit.

  - `ending_at: string`

    End of the period this row covers (exclusive), as an RFC 3339 UTC timestamp: the end of the row's time bucket when a time-bucket width is set; otherwise the requested `ending_at` (or, when omitted, the earlier of now and `starting_at` plus 31 days) rounded down to the hour, because without a time bucket the report covers whole hours.

    format: date-time

  - `group: BetaAnalyticsUsageGroup`

    The dimension values this row's usage is broken out by.

    - `actor: BetaAnalyticsActor or null`

      The identity the usage is attributed to: the user if one is attributed, else the service account, else the federated (cloud-platform) identity, else the API key. Populated only when `actor` is in `group_by[]`; null for usage with no attributable identity, and for users' and federated identities' usage when the reader is a member who can see only some workspaces. Distinct identities the server cannot render also read null, each as its own row.

      - `BetaAnalyticsReportUserActor object`

        - `type: "user_actor"`

          Actor type. Always `"user_actor"`.

        - `deleted: boolean`

          True when the account has been deleted, or when the user is no longer a member of the organization or its associated organizations (for example, their membership was removed or they were deprovisioned via your identity provider). `email_address` and `name` follow the rules described on those fields. The `user_id` is still populated for reconciliation.

        - `email_address: string or null`

          The user's current email address, including for most users who are no longer members of the organization. Null when the account has been deleted and for system-minted service accounts. Can also be withheld (null) for a user who is no longer a member.

        - `name: string or null`

          The user's current full name. `"Deleted User"` when the account has been deleted, or when the user is no longer a member and the organization hides removed users' names. Otherwise null when the user has not set one, or when `email_address` is withheld.

        - `user_id: string`

          Tagged user ID.

      - `BetaAnalyticsServiceAccountActor object`

        - `type: "service_account_actor"`

        - `service_account_id: string`

          Tagged service account ID.

      - `BetaAnalyticsFederatedActor object`

        - `type: "federated_actor"`

        - `provider: BetaAnalyticsFederatedActorProvider`

          The trusted provider that asserted the caller's identity.

          - `BetaAnalyticsFederatedActorAWSProvider object`

            - `type: "aws"`

            - `account_id: string`

              The AWS account the organization is bound to.

            - `signed_principal: string`

              The AWS-signed ARN of the IAM principal that made the requests.

          - `BetaAnalyticsFederatedActorAzureProvider object`

            - `type: "azure"`

            - `subscription_id: string`

              The Azure subscription the organization is bound to.

          - `BetaAnalyticsFederatedActorGCPProvider object`

            - `type: "gcp"`

            - `project_number: string`

              The Google Cloud project the organization is bound to.

          - `BetaAnalyticsFederatedActorOIDCProvider object`

            - `type: "oidc"`

            - `issuer: string or null`

              The federation issuer's URL.

        - `subject: string or null`

          The provider's identifier for the caller: on `aws`, the IAM principal ARN (one role is one actor across its sessions); on `gcp`, the caller's IAM principal identifier as Google Cloud reports it, such as `serviceAccount:<email>`, `user:<email>`, or a `principal://...` URI.

      - `BetaAnalyticsAPIActor object`

        - `type: "api_actor"`

        - `api_key_id: string`

          Tagged API key ID.

    - `actor_type: BetaAnalyticsActorType or null`

      Kind of identity the usage is attributed to; matches `actor.type` when `actor` is set. Populated only when `actor_type` is in `group_by[]`.

      - `"api_actor"`

      - `"federated_actor"`

      - `"service_account_actor"`

      - `"user_actor"`

    - `agent_id: string or null`

      Claude Managed Agents agent whose session incurred the usage. Populated only when `agent_id` is in `group_by[]`; null for usage outside a managed session.

    - `api_key_id: string or null`

      API key that authenticated the requests, as a tagged API key ID, whichever identity `actor` resolves to. Populated only when `api_key_id` is in `group_by[]`; null for usage not authenticated by an API key.

    - `claude_project_id: string or null`

      claude.ai Project the usage ran in, as its Project ID (for example `claude_proj_...` or `chan_...`), never the Project name. Claude Enterprise organizations only: where the organization can't use this dimension, a request that groups or filters by it gets a 400. Null unless `claude_project_id` is in `group_by[]`; also null for usage outside a Project, for products that do not record a Project, for most usage from before Project IDs were captured, and for some usage that had no Project assigned when it ran. Grouping by it cannot be combined with `group_by[]=rbac_group_id` or the `rbac_group_ids[]` filter. Grouped only by it, by Project tags, or by both (on `/cost`, `cost_type` and `token_type` don't count as other dimensions), the date range may span at most 3 days with `time_bucket_width` "1h" and at most 6 hours with "1m"; a parent organization's API key can group by it only with daily buckets or none, and can't group by a Project tag. Grouping by it or a Project tag with any other dimension needs daily buckets or none, an `ending_at`, and a date range of at most 3 days; a parent organization's API key can't group that way.

    - `claude_tag_category: BetaAnalyticsClaudeTagCategory or null`

      Claude Tag (Claude in Slack) spend category: `engaged` (a person addressed Claude in a channel or thread), `proactive` (Claude responded without being addressed), `scheduled` (a scheduled routine ran), `monitoring` (Claude watching a channel it was asked to monitor), or `dm` (direct messages with Claude). Populated only when `claude_tag_category` is in `group_by[]`; null for usage that is not Claude Tag. New categories may be added over time.

      - `"dm"`

      - `"engaged"`

      - `"monitoring"`

      - `"proactive"`

      - `"scheduled"`

    - `claude_tag_user_id: string or null`

      Slack user ID (for example `U0123ABCDEF`) of the member the Claude Tag (Claude in Slack) usage is attributed to, not a claude.ai user ID. Populated only when `claude_tag_user_id` is in `group_by[]`; null for usage that is not Claude Tag and for Claude Tag usage that is not attributed to a single user (for example `monitoring`, and `proactive` usage Claude initiated), so per-user rows can sum to less than the Claude Tag total. Cannot be combined with `group_by[]=rbac_group_id` or the `rbac_group_ids[]` filter.

    - `context_window: BetaAnalyticsContextWindow or null`

      Context-window pricing tier of the usage or cost. Null unless `context_window` is in `group_by[]`; it can also be null on grouped rows with no context-window tier, such as code execution.

      - `"0-200k"`

      - `"200k-1M"`

    - `deployment_id: string or null`

      Deployment that started the Claude Managed Agents session. Populated only when `deployment_id` is in `group_by[]`; null for usage outside a managed session and for sessions no deployment started.

    - `environment_id: string or null`

      Claude Managed Agents environment the session ran in. Populated only when `environment_id` is in `group_by[]`; null for usage outside a managed session.

    - `inference_geo: BetaAnalyticsUsageCostInferenceGeo or null`

      Inference region of the usage or cost. Null unless `inference_geo` is in `group_by[]`; it can also be null on grouped rows where the region is not set (the rows that `inference_geos[]=not_available` matches).

      - `"global"`

      - `"us"`

    - `model: string or null`

      Model that produced the usage or cost, as a model name in the form the `models[]` filter accepts (for example, `claude-opus-5-5`). Null unless `model` is in `group_by[]`; it can also be null on grouped rows whose usage or cost is not attributed to a specific model, such as code execution or some flat fees.

    - `organization_id: string or null`

      UUID of the child organization the usage belongs to, on a parent organization's report across its children. Null unless `organization_id` is in `group_by[]`.

    - `product: string or null`

      Product surface that produced the usage or cost. Null unless product is in `group_by[]`; it can also be null on grouped rows whose usage cannot be attributed to a known surface. Values include `chat`, `claude_code`, `cowork`, `office_agent`, `claude_in_chrome`, `claude_design`, `claude_tag`, `chat_cowork_unified`, `claude_meetings`, and `science`. `claude_tag` is Claude Tag, the Claude product in Slack. `chat_cowork_unified` is Chat and Cowork unified, Cowork's features inside claude.ai chat: chat and Cowork usage by a member who has it turned on is reported under this value instead of `chat` or `cowork`. It is accepted as a filter only where Chat and Cowork unified is available. `claude_meetings` is work that Claude Meetings runs for the organization rather than for a user account. Some of that work is reported under `claude_code` instead, including work from before the organization's reports began to show `claude_meetings`. Other Claude Meetings usage, such as Claude using a member's connectors in a meeting, is reported as a member's own usage and not under `claude_meetings`. `science` is Claude Science. Use of the Claude Science plugin in chat and Cowork can be reported under `chat`, `cowork`, or `chat_cowork_unified` instead. `cc_security_autopatch` is work that Claude Security runs for the organization. Some unattributed usage is reported as "other".

    - `rbac_group_id: string or null`

      RBAC group (team) the usage is attributed to, in the public tagged `rbac_group_...` spelling — the same spelling the activity resources use for this key, so the same team has one id across resources and it round-trips as an `rbac_group_ids[]` filter value. Populated only when `rbac_group_id` is in `group_by[]`. Any-membership semantics: a user in several groups contributes their full usage to each of those groups' rows, so the named-group rows overlap and their sum can exceed the org total. A null value is the single unassigned row: users in no group on that (UTC) day. For the true org total, run the same query without `group_by[]`.

    - `service_tier: BetaAnalyticsServiceTier or null`

      Service tier the usage was served at. Populated only when `service_tier` is in `group_by[]`; null for usage with no service tier (for example, code execution).

      - `"batch"`

      - `"flex"`

      - `"flex_discount"`

      - `"priority"`

      - `"priority_on_demand"`

      - `"standard"`

    - `session_id: string or null`

      Claude Managed Agents session that incurred the usage. Populated only when `session_id` is in `group_by[]`; null for usage outside a managed session.

    - `slack_channel_id: string or null`

      Slack channel the usage originated from. Populated only when `slack_channel_id` is in `group_by[]`; null for usage outside Slack, for some Claude Tag usage that has no channel recorded, and for usage recorded before channel attribution was enabled.

    - `speed: BetaAnalyticsSpeed or null`

      Inference speed mode of the usage or cost: `fast` or `standard`. Null unless `speed` is in `group_by[]`.

      - `"fast"`

      - `"standard"`

    - `tags: map[map[string]] or null`

      The row's value for each tag in `group_by[]`, under its namespace, as in `{"claude_project": {"cost_code": "CC4410"}}`. A value is null for usage with no value for that key. Keys match ignoring case, so a row's key can differ in case from the key you sent. Under `claude_apps`, a value that isn't one of the key's values shows as `anthropic:unknown:<id>`, where `<id>` is the value's ID, or as `anthropic:unknown` if it has no ID. You can filter on these labels. Null unless a tag is in `group_by[]`.

    - `user_profile_id: string or null`

      User profile the usage was attributed to, as a tagged `uprof_` ID. Populated only when `user_profile_id` is in `group_by[]`; null for usage that named no profile.

    - `workspace_id: string or null`

      Workspace the usage occurred in, as a tagged workspace ID, including a Claude Platform organization's default workspace. Populated only when `workspace_id` is in `group_by[]`; null for usage in a Claude Enterprise organization's default workspace, which is its only workspace.

  - `starting_at: string`

    Start of the period this row covers (inclusive), as an RFC 3339 UTC timestamp: the start of the row's time bucket when a time-bucket width is set, otherwise the requested `starting_at` rounded down to the hour.

    format: date-time

  - `usage: BetaAnalyticsUsageMetrics`

    Token usage for this row.

    - `cache_creation: BetaCacheCreation`

      The number of input tokens for cache creation.

      - `ephemeral_1h_input_tokens: number`

        The number of input tokens used to create the 1 hour cache entry.

        default: 0, minimum: 0

      - `ephemeral_5m_input_tokens: number`

        The number of input tokens used to create the 5 minute cache entry.

        default: 0, minimum: 0

    - `cache_read_input_tokens: number`

      The number of input tokens read from the cache.

    - `output_tokens: number`

      The number of output tokens generated.

    - `requests: number or null`

      Number of API requests in this row's scope. For sandbox / code-execution events, this counts execution spans rather than HTTP requests (these rows surface with `product: null`).

    - `server_tool_use: BetaAnalyticsServerToolUse`

      Server-side tool usage metrics.

      - `web_search_requests: number`

        The number of web search requests made.

    - `total_tokens: number`

      Total token count across all token types. This is the value the default `order_by` (`total_tokens`) sorts on.

    - `uncached_input_tokens: number`

      The number of uncached input tokens processed.

- `data_refreshed_at: string or null`

  RFC 3339 timestamp of the export this response was served from. Null when no export yet covers any part of the requested range, in which case `data` is empty. Data beyond this watermark is incomplete; for stable results, set `ending_at` to this value or earlier. Data is typically refreshed every 4 hours. Values can be revised as late events arrive and reconciliation runs, until about 7 days after the end of the calendar month the usage falls in; for example, values for October 1 can change until about November 7.

  format: date-time

- `has_more: boolean`

  Whether another page is available. When true, pass `next_page` as the `page` parameter to fetch it.

- `next_page: string or null`

  Opaque cursor for the next page, or null when `has_more` is false. Pass it as the `page` parameter, keeping the other parameters unchanged. A cursor can expire after the underlying data refreshes; the request then returns HTTP 410 and pagination must restart from the first page.

#### Errors

Any method can also return the general [HTTP errors](https://platform.claude.com/docs/en/api/errors?sdk=http).

Each code below is the value of `error.details.error_code` in the response body.

- `cmek_key_disabled` (HTTP status 400)

  The workspace's customer-managed encryption key is disabled or revoked. Re-enable the key, then retry.

#### Example

```bash
curl -G https://api.anthropic.com/v1/organizations/analytics/usage \
    -H 'anthropic-version: 2026-10-21' \
    -H 'anthropic-beta: analytics-usage-cost-2026-08-24' \
    -H "Authorization: Bearer $ANTHROPIC_API_KEY" \
    -d 'starting_at=2026-09-01T00:00:00Z'
```

##### Response (200)

```json
{
  "data": [
    {
      "ending_at": "2026-10-01T00:00:00Z",
      "group": {
        "actor": {
          "deleted": false,
          "email_address": "user@example.com",
          "name": "Jane Doe",
          "type": "user_actor",
          "user_id": "user_01WxYzAbCdEfGhJkMnPqRsTu"
        },
        "actor_type": "user_actor",
        "agent_id": "agent_01VHd3EAGJ6PLkP9LM7DDu3f",
        "api_key_id": "apikey_01BcDeFgHjKmNpQrStUvWxYz",
        "claude_project_id": "claude_proj_01Nm7PqRsTuVwXyZaBcDeFgH",
        "claude_tag_category": "dm",
        "claude_tag_user_id": "U0123ABCDEF",
        "context_window": "0-200k",
        "deployment_id": "depl_01JFC6ihzZHtAuyHsaENdJhY",
        "environment_id": "env_017oTjuGedHtjhJauVC5xGJD",
        "inference_geo": "global",
        "model": "claude-opus-5-5",
        "organization_id": "12345678-1234-5678-1234-567812345678",
        "product": "chat",
        "rbac_group_id": "rbac_group_012rppKaSVsmTo6NqRDXQXNF",
        "service_tier": "standard",
        "session_id": "sesn_0187kPDyNCwibNNvfaPEApCJ",
        "slack_channel_id": "C0123ABCDEF",
        "speed": "fast",
        "tags": {
          "foo": {
            "foo": "string"
          }
        },
        "user_profile_id": "uprof_01M33NeYUQK2WV9PpYcsPHLi",
        "workspace_id": "wrkspc_01AbCdEfGhJkLmNpQrStUvWx"
      },
      "starting_at": "2026-09-01T00:00:00Z",
      "usage": {
        "cache_creation": {
          "ephemeral_1h_input_tokens": 0,
          "ephemeral_5m_input_tokens": 0
        },
        "cache_read_input_tokens": 3200000,
        "output_tokens": 891000,
        "requests": 128,
        "server_tool_use": {
          "web_search_requests": 10
        },
        "total_tokens": 5375500,
        "uncached_input_tokens": 1284500
      }
    }
  ],
  "data_refreshed_at": "2026-10-01T04:02:11Z",
  "has_more": true,
  "next_page": "next_page"
}
```

#### Example (Claude Platform on AWS)

```bash
curl -G https://aws-external-anthropic.$AWS_REGION.api.aws/v1/organizations/analytics/usage \
    -H 'anthropic-version: 2026-10-21' \
    -H 'anthropic-beta: analytics-usage-cost-2026-08-24' \
    --aws-sigv4 "aws:amz:$AWS_REGION:aws-external-anthropic" \
    --user "$AWS_ACCESS_KEY_ID:$AWS_SECRET_ACCESS_KEY" \
    -H "x-amz-security-token: $AWS_SESSION_TOKEN" \
    -H "anthropic-workspace-id: $ANTHROPIC_AWS_WORKSPACE_ID" \
    -d 'starting_at=2026-09-01T00:00:00Z'
```

#### Example (Google Cloud, Anthropic managed)

```bash
curl -G https://claude.googleapis.com/v1/projects/$ANTHROPIC_GOOGLE_CLOUD_PROJECT/locations/global/claudeOrganization/invoke/v1/organizations/analytics/usage \
    -H 'anthropic-version: 2026-10-21' \
    -H 'anthropic-beta: analytics-usage-cost-2026-08-24' \
    -H "Authorization: Bearer $(gcloud auth application-default print-access-token)" \
    -d 'starting_at=2026-09-01T00:00:00Z'
```

## Analytics › Cost

### Get Cost By Dimension

**GET** `/v1/organizations/analytics/cost`

Get cost in USD across a date range, broken out by dimension.

Returns one row per combination of the requested `group_by[]`
dimensions (and time bucket, when `time_bucket_width` is set) that has
cost in the range, ranked by spend or ordered by time bucket; every
combination is returned across pages. With no `group_by[]` and no
`time_bucket_width`, a single row aggregates the whole range. Includes
all cost, whether or not it is attributable to a seat user. Requires an
API key with the `read:analytics` scope, or an Admin API key. This
endpoint is in beta and is not available to organizations with HIPAA
readiness enabled: their API requests return a 400 error. A parent
organization's report across its child organizations leaves out the child
organizations that have HIPAA readiness enabled. If the parent has child
organizations and all of them have HIPAA readiness enabled, the request
returns a 400 error.

#### Query parameters

- `starting_at: string`

  Start of range, inclusive. RFC 3339 tz-aware. Must be no earlier than 2026-01-01T00:00:00Z and, on the first page, on a UTC day no more than 456 days before the current UTC day.

  format: date-time

- `"actor_ids[]": optional array of string`

  Filter to usage attributed to specific identities, by tagged ID: a `user_...`, `svac_...` (service account), or `apikey_...` ID. An `apikey_` entry matches only usage attributed to the key itself, not usage on that key attributed to a user or service account (use `api_key_ids[]` for every request a key authenticated). Federated identities have no tagged ID; select them with `actor_types[]`. Use `group_by[]=actor` to break out per-identity values.

  maxItems: 100

- `"actor_types[]": optional array of BetaAnalyticsActorType`

  Filter to usage attributed to specific kinds of identity. Use `group_by[]=actor_type` to break out per-kind values.

  maxItems: 100

  - `"api_actor"`

  - `"federated_actor"`

  - `"service_account_actor"`

  - `"user_actor"`

- `"agent_ids[]": optional array of string`

  Filter to usage incurred by sessions of specific Claude Managed Agents agents. Use `group_by[]=agent_id` to break out per-agent values.

  maxItems: 100

- `"api_key_ids[]": optional array of string`

  Filter to usage authenticated by specific API keys, by tagged API key ID (`apikey_...`), whichever identity the usage is attributed to. Include an empty entry (`api_key_ids[]=`) to also match usage that no API key authenticated. Use `group_by[]=api_key_id` to break out per-key values; usage without a key has a null `api_key_id`.

  maxItems: 100

- `"claude_project_ids[]": optional array of string`

  Filter to usage in specific claude.ai Projects, by Project ID (for example `claude_proj_...` or `chan_...`), matched exactly. Usage outside a Project never matches. Use `group_by[]=claude_project_id` to break out per-Project values.

  maxItems: 100

- `"claude_tag_categories[]": optional array of BetaAnalyticsClaudeTagCategory`

  Filter to Claude Tag (Claude in Slack) usage in specific spend categories. Usage with no category never matches. Use `group_by[]=claude_tag_category` to break out per-category values.

  maxItems: 100

  - `"dm"`

  - `"engaged"`

  - `"monitoring"`

  - `"proactive"`

  - `"scheduled"`

- `"claude_tag_user_ids[]": optional array of string`

  Filter to Claude Tag (Claude in Slack) usage attributed to specific Slack users, by Slack user ID (for example `U0123ABCDEF`), not claude.ai user ID. Usage that is not Claude Tag, and Claude Tag usage not attributed to a single user, never matches. Use `group_by[]=claude_tag_user_id` to break out per-user values.

  maxItems: 100

- `"context_windows[]": optional array of BetaAnalyticsContextWindow`

  Filter to specific context-window pricing tiers. Use `group_by[]=context_window` to break out per-tier values.

  maxItems: 100

  - `"0-200k"`

  - `"200k-1M"`

- `"deployment_ids[]": optional array of string`

  Filter to usage incurred by Claude Managed Agents sessions that specific deployments started. Use `group_by[]=deployment_id` to break out per-deployment values.

  maxItems: 100

- `ending_at: optional string`

  End of range, exclusive. Required when `time_bucket_width` is set. Without `time_bucket_width`, defaults to the earlier of now and `starting_at` + 31 days. The range may span at most 31 days. With `claude_project_id` or a tag in `group_by[]`, the limit can be lower and `ending_at` can be required: see the `claude_project_id` row field and `group_by[]`. A `starting_at` or `ending_at` in the last second of a minute, such as 23:59:59, counts as the start of the next minute.

  format: date-time

- `"environment_ids[]": optional array of string`

  Filter to usage incurred by Claude Managed Agents sessions that ran in specific environments. Use `group_by[]=environment_id` to break out per-environment values.

  maxItems: 100

- `exclude_deleted_users: optional boolean`

  If true, omit rows whose `actor` is a `user_actor` with `deleted: true`. Requires `group_by[]=actor`. Rows for other actor types, and rows whose `actor` is null, are always kept. A page may contain fewer than `limit` rows; use `has_more` and `next_page` to paginate as usual.

  default: false

- `"group_by[]": optional array of BetaAnalyticsCostGroupBy or string`

  Dimensions to break cost out by (at most 5, not counting `cost_type` and `token_type`): one row per combination of their values with cost in the range (and per time bucket, when `time_bucket_width` is set), every combination returned across pages rather than a capped top set. `cost_type` and `token_type` do not count toward `limit`: `cost_type` returns one row per cost component (tokens, web search, code execution, and `session_usage`, Claude Managed Agents session time); `token_type` returns one row per token type, each with `cost_type: "tokens"`; combining both returns the per-token-type rows plus the web-search, code-execution and session-usage rows. When omitted, a single row aggregates the whole range. Also takes up to 5 claude.ai Project tags, as `tags.claude_project[<key>]`, such as `tags.claude_project[cost_code]`; these don't count toward the 5 dimensions. `tags.claude_apps[<key>]` tags work the same way, and the two kinds share the limit of 5. A `tags.claude_apps[<key>]` tag shows the chat or session's value for usage with no `claude_project_id`, and otherwise the Project's value. If the Project has no value for the key, it's null. A value set on a chat or session while it's in that Project may or may not count. With `time_bucket_width` "1h" or "1m", `group_by[]` takes only 1 tag. Grouping by a tag has the date-range limits given on the `claude_project_id` row field, and cannot be combined with `group_by[]=rbac_group_id` or the `rbac_group_ids[]` filter. For those date-range limits, one `tags.claude_apps[<key>]` key counts as grouping by Project. Beside `claude_project_id`, it needs daily buckets or none. Beside a Project tag or another `tags.claude_apps[<key>]` key, it counts as another dimension for those limits, though not toward the 5 dimensions. For a parent organization's API key, or where the organization can't use these tags, a request that groups by one gets a 400.

  maxItems: 100

  - `BetaAnalyticsCostGroupBy = "actor" or "actor_type" or "agent_id" or 20 more`

    - `"actor"`

    - `"actor_type"`

    - `"agent_id"`

    - `"api_key_id"`

    - `"claude_project_id"`

    - `"claude_tag_category"`

    - `"claude_tag_user_id"`

    - `"context_window"`

    - `"cost_type"`

    - `"deployment_id"`

    - `"environment_id"`

    - `"inference_geo"`

    - `"model"`

    - `"organization_id"`

    - `"product"`

    - `"rbac_group_id"`

    - `"service_tier"`

    - `"session_id"`

    - `"slack_channel_id"`

    - `"speed"`

    - `"token_type"`

    - `"user_profile_id"`

    - `"workspace_id"`

  - `string`

- `"inference_geos[]": optional array of BetaAnalyticsInferenceGeoFilter`

  Filter to specific inference regions. `not_available` matches rows where the region is unset. Use `group_by[]=inference_geo` to break out per-region values.

  maxItems: 100

  - `"global"`

  - `"not_available"`

  - `"us"`

- `limit: optional number`

  Number of rows per page (1-1000, default 20). `cost_type`/`token_type` fan-out rows (cost endpoint only) do not count toward this limit, so `data` can exceed it.

  default: 20, minimum: 1, maximum: 1000

- `"models[]": optional array of string`

  Models to include. Defaults to all models. Use `group_by[]=model` to break out per-model values.

  maxItems: 100

- `order: optional BetaAnalyticsUsageCostSortOrder`

  Sort direction of the `order_by` metric, or of the time buckets when `order_by` is `time` and `time_bucket_width` is set. Defaults to `desc`.

  - `"asc"`

  - `"desc"`

- `order_by: optional BetaAnalyticsCostOrderBy`

  Row order. A metric ranks rows by that metric in the `order` direction. `time` orders rows by time bucket in the `order` direction (newest first by default) and, within a bucket, by `amount`, highest first. `time` takes effect only with `time_bucket_width`; without it, `time` is the same as `amount`. Defaults to `amount`.

  - `"amount"`

  - `"list_amount"`

  - `"time"`

- `"organization_ids[]": optional array of string`

  Filter a parent organization's report to specific child organizations, by organization UUID or `org_` ID; an ID that is not one of its child organizations matches nothing. The report leaves out child organizations with HIPAA readiness enabled, and naming one returns a 400 error. Requires an API key created at the parent organization level. Use `group_by[]=organization_id` to break out per-organization values.

  maxItems: 100

- `page: optional string`

  Opaque cursor from a previous response's `next_page` field.

- `"products[]": optional array of BetaAnalyticsUsageCostProductFilter`

  Product surfaces to include. Defaults to all products.

  maxItems: 100

  - `"chat"`

  - `"chat_cowork_unified"`

  - `"claude_code"`

  - `"claude_console"`

  - `"claude_design"`

  - `"claude_in_chrome"`

  - `"claude_meetings"`

  - `"claude_tag"`

  - `"cowork"`

  - `"managed_agents_api"`

  - `"message_batches_api"`

  - `"messages_api"`

  - `"office_agent"`

  - `"science"`

- `"rbac_group_ids[]": optional array of string`

  Filter to usage attributed to specific RBAC groups. Accepts tagged RBAC group IDs (`rbac_group_...`) or bare group UUIDs. A row matches when the user belonged to any of the listed groups on the (UTC) day the usage occurred; usage with no group attribution never matches.

  maxItems: 100

- `"service_tiers[]": optional array of BetaAnalyticsServiceTier`

  Filter to specific service tiers. Use `group_by[]=service_tier` to break out per-tier values.

  maxItems: 100

  - `"batch"`

  - `"flex"`

  - `"flex_discount"`

  - `"priority"`

  - `"priority_on_demand"`

  - `"standard"`

- `"session_ids[]": optional array of string`

  Filter to usage incurred by specific Claude Managed Agents sessions, by tagged session ID (`sesn_...`). Use `group_by[]=session_id` to break out per-session values.

  maxItems: 100

- `"slack_channel_ids[]": optional array of string`

  Filter to usage originating from specific Slack channels. Use `group_by[]=slack_channel_id` to break out per-channel values.

  maxItems: 100

- `"speeds[]": optional array of BetaAnalyticsSpeed`

  Filter to fast or standard inference mode. Use `group_by[]=speed` to break out per-mode values.

  maxItems: 100

  - `"fast"`

  - `"standard"`

- `tags: optional object`

  Filters by tag value. `tags[claude_project][cost_code][]=CC4410` matches the tags of the claude.ai Project the usage ran in. `tags[claude_apps][cost_code][]=CC4410` matches the value that `tags.claude_apps[cost_code]` shows in `group_by[]`. Values for one key combine with OR, and different keys combine with AND. An empty value matches usage with no value for that key. A request may hold at most 20 values across all keys. A filter's keys and values are part of the URL, so they can appear in request logs. For a parent organization's API key, or where the organization can't use these tags, a request with this filter gets a 400.

  - `claude_apps: optional map[array of string]`

  - `claude_project: optional map[array of string]`

- `time_bucket_width: optional BetaAnalyticsTimeBucketWidth`

  Time-bucket granularity. When set, rows are returned per time bucket (one per bucket and dimension combination with usage) and each row's `starting_at` and `ending_at` are that bucket's bounds; the time bucket counts toward `limit`. `ending_at` is required when `time_bucket_width` is set, and with `time_bucket_width="1m"` the range may span at most 24 hours, or 6 hours when `group_by[]` has `claude_project_id` or a tag. When omitted, each row aggregates the requested range with `starting_at` and `ending_at` each rounded down to the hour.

  - `"1d"`

  - `"1h"`

  - `"1m"`

- `"user_profile_ids[]": optional array of string`

  Filter to usage attributed to specific user profiles, by tagged user profile ID (`uprof_...`). Use `group_by[]=user_profile_id` to break out per-profile values.

  maxItems: 100

- `"workspace_ids[]": optional array of string`

  Filter to usage in specific workspaces, by tagged workspace ID (`wrkspc_...`). Use `group_by[]=workspace_id` to break out per-workspace values.

  maxItems: 100

#### Headers

- `"anthropic-version": optional string`

  The version of the Claude API you want to use.

  Read more about versioning and our version history [here](https://platform.claude.com/docs/en/api/versioning?sdk=http).

- `"anthropic-beta": array of AnthropicBeta`

  This endpoint is in beta: requests must send `analytics-usage-cost-2026-08-24` in this header.

  - `string`

  - `"computer-use-2024-10-22"`

  - `"computer-use-2025-01-24"`

  - `"output-128k-2025-02-19"`

  - `"mcp-client-2025-04-04"`

  - `"mcp-client-2025-11-20"`

  - `"dev-full-thinking-2025-05-14"`

  - `"interleaved-thinking-2025-05-14"`

  - `"code-execution-2025-05-22"`

  - `"context-1m-2025-08-07"`

  - `"context-management-2025-06-27"`

  - `"model-context-window-exceeded-2025-08-26"`

  - `"fast-mode-2026-02-01"`

  - `"output-300k-2026-03-24"`

  - `"user-profiles-2026-03-24"`

  - `"user-profiles-2026-08-18"`

  - `"user-profiles-2026-09-04"`

  - `"advisor-tool-2026-03-01"`

  - `"managed-agents-2026-04-01"`

  - `"dreaming-2026-04-21"`

  - `"thinking-token-count-2026-05-13"`

  - `"server-side-fallback-2026-06-01"`

  - `"server-side-fallback-2026-07-01"`

  - `"fallback-credit-2026-06-01"`

  - `"fallback-credit-2026-07-01"`

  - `"agent-memory-2026-07-22"`

  - `"mid-conversation-tool-changes-2026-07-01"`

  - `"compact-2026-01-12"`

  - `"computer-use-2025-11-24"`

  - `"mcp-tunnels-2026-06-22"`

  - `"structured-outputs-2025-11-13"`

  - `"task-budgets-2026-03-13"`

  - `"thinking-display-updates-2026-08-18"`

  - `"mid-conversation-output-config-2026-07-01"`

  - `"thinking-binding-controls-2026-08-01"`

  - `"mid-conversation-system-clear-at-2026-08-21"`

  - `"compact-2026-09-04"`

  - `"inline-tools-2026-09-15"`

  - `"mcp-client-2026-09-15"`

  - `"ce-plugins-2026-09-01"`

  - `"spend-limit-reads-2026-09-26"`

  - `"telemetry-destinations-2026-08-11"`

  - `"webhooks-2026-10-07"`

  - `"admin-user-sign-out-2026-10-08"`

  - `"message-threads-2026-08-12"`

  - `"analytics-usage-cost-2026-08-24"`

  - `"experimental-claude-tag-2026-10-21"`

  - `"admin-ip-allowlist-2026-10-22"`

  - `"ce-claude-code-managed-settings-2026-10-06"`

  - `"ce-connectors-2026-09-16"`

  - `"ce-project-tags-2026-10-09"`

  - `"efs-2026-10-01"`

  - `"google-managed-data-controls-2026-09-01"`

  - `"mcp-client-2026-11-21"`

  - `"platform-efs-attestation-2026-11-05"`

  - `"resumption-2026-10-08"`

  - `"thinking-display-titles-2026-12-01"`

  - `"user-profiles-billing-2026-10-01"`

#### Returns

- `data: array of BetaAnalyticsCostItem`

  Rows for this page, in the order set by `order_by` and `order`: one per combination of the `group_by[]` dimensions (and per time bucket, when `time_bucket_width` is set) with usage or cost in the range, or a single row when neither is set. Rows split out by `cost_type` or `token_type` (cost endpoint only) stay adjacent and are ranked as one unit.

  - `cost: BetaAnalyticsCostMetrics`

    Cost for this row.

    - `amount: string`

      Amount (post-discount, pre-credit) in fractional cents (minor units).

    - `currency: string`

      Currency code for the cost amount. Currently always `"USD"`.

      default: USD

    - `list_amount: string`

      List-price amount (pre-discount) in fractional cents.

    - `requests: number or null`

      Number of API requests in this row's scope. Null when `group_by` includes `cost_type` or `token_type` (the count has no per-component attribution; read it from the ungrouped response). For sandbox / code-execution events, this counts execution spans rather than HTTP requests (these rows surface with `product: null`).

  - `ending_at: string`

    End of the period this row covers (exclusive), as an RFC 3339 UTC timestamp: the end of the row's time bucket when a time-bucket width is set; otherwise the requested `ending_at` (or, when omitted, the earlier of now and `starting_at` plus 31 days) rounded down to the hour, because without a time bucket the report covers whole hours.

    format: date-time

  - `group: BetaAnalyticsCostGroup`

    The dimension values this row's cost is broken out by.

    - `actor: BetaAnalyticsActor or null`

      The identity the usage is attributed to: the user if one is attributed, else the service account, else the federated (cloud-platform) identity, else the API key. Populated only when `actor` is in `group_by[]`; null for usage with no attributable identity, and for users' and federated identities' usage when the reader is a member who can see only some workspaces. Distinct identities the server cannot render also read null, each as its own row.

      - `BetaAnalyticsReportUserActor object`

        - `type: "user_actor"`

          Actor type. Always `"user_actor"`.

        - `deleted: boolean`

          True when the account has been deleted, or when the user is no longer a member of the organization or its associated organizations (for example, their membership was removed or they were deprovisioned via your identity provider). `email_address` and `name` follow the rules described on those fields. The `user_id` is still populated for reconciliation.

        - `email_address: string or null`

          The user's current email address, including for most users who are no longer members of the organization. Null when the account has been deleted and for system-minted service accounts. Can also be withheld (null) for a user who is no longer a member.

        - `name: string or null`

          The user's current full name. `"Deleted User"` when the account has been deleted, or when the user is no longer a member and the organization hides removed users' names. Otherwise null when the user has not set one, or when `email_address` is withheld.

        - `user_id: string`

          Tagged user ID.

      - `BetaAnalyticsServiceAccountActor object`

        - `type: "service_account_actor"`

        - `service_account_id: string`

          Tagged service account ID.

      - `BetaAnalyticsFederatedActor object`

        - `type: "federated_actor"`

        - `provider: BetaAnalyticsFederatedActorProvider`

          The trusted provider that asserted the caller's identity.

          - `BetaAnalyticsFederatedActorAWSProvider object`

            - `type: "aws"`

            - `account_id: string`

              The AWS account the organization is bound to.

            - `signed_principal: string`

              The AWS-signed ARN of the IAM principal that made the requests.

          - `BetaAnalyticsFederatedActorAzureProvider object`

            - `type: "azure"`

            - `subscription_id: string`

              The Azure subscription the organization is bound to.

          - `BetaAnalyticsFederatedActorGCPProvider object`

            - `type: "gcp"`

            - `project_number: string`

              The Google Cloud project the organization is bound to.

          - `BetaAnalyticsFederatedActorOIDCProvider object`

            - `type: "oidc"`

            - `issuer: string or null`

              The federation issuer's URL.

        - `subject: string or null`

          The provider's identifier for the caller: on `aws`, the IAM principal ARN (one role is one actor across its sessions); on `gcp`, the caller's IAM principal identifier as Google Cloud reports it, such as `serviceAccount:<email>`, `user:<email>`, or a `principal://...` URI.

      - `BetaAnalyticsAPIActor object`

        - `type: "api_actor"`

        - `api_key_id: string`

          Tagged API key ID.

    - `actor_type: BetaAnalyticsActorType or null`

      Kind of identity the usage is attributed to; matches `actor.type` when `actor` is set. Populated only when `actor_type` is in `group_by[]`.

      - `"api_actor"`

      - `"federated_actor"`

      - `"service_account_actor"`

      - `"user_actor"`

    - `agent_id: string or null`

      Claude Managed Agents agent whose session incurred the usage. Populated only when `agent_id` is in `group_by[]`; null for usage outside a managed session.

    - `api_key_id: string or null`

      API key that authenticated the requests, as a tagged API key ID, whichever identity `actor` resolves to. Populated only when `api_key_id` is in `group_by[]`; null for usage not authenticated by an API key.

    - `claude_project_id: string or null`

      claude.ai Project the usage ran in, as its Project ID (for example `claude_proj_...` or `chan_...`), never the Project name. Claude Enterprise organizations only: where the organization can't use this dimension, a request that groups or filters by it gets a 400. Null unless `claude_project_id` is in `group_by[]`; also null for usage outside a Project, for products that do not record a Project, for most usage from before Project IDs were captured, and for some usage that had no Project assigned when it ran. Grouping by it cannot be combined with `group_by[]=rbac_group_id` or the `rbac_group_ids[]` filter. Grouped only by it, by Project tags, or by both (on `/cost`, `cost_type` and `token_type` don't count as other dimensions), the date range may span at most 3 days with `time_bucket_width` "1h" and at most 6 hours with "1m"; a parent organization's API key can group by it only with daily buckets or none, and can't group by a Project tag. Grouping by it or a Project tag with any other dimension needs daily buckets or none, an `ending_at`, and a date range of at most 3 days; a parent organization's API key can't group that way.

    - `claude_tag_category: BetaAnalyticsClaudeTagCategory or null`

      Claude Tag (Claude in Slack) spend category: `engaged` (a person addressed Claude in a channel or thread), `proactive` (Claude responded without being addressed), `scheduled` (a scheduled routine ran), `monitoring` (Claude watching a channel it was asked to monitor), or `dm` (direct messages with Claude). Populated only when `claude_tag_category` is in `group_by[]`; null for usage that is not Claude Tag. New categories may be added over time.

      - `"dm"`

      - `"engaged"`

      - `"monitoring"`

      - `"proactive"`

      - `"scheduled"`

    - `claude_tag_user_id: string or null`

      Slack user ID (for example `U0123ABCDEF`) of the member the Claude Tag (Claude in Slack) usage is attributed to, not a claude.ai user ID. Populated only when `claude_tag_user_id` is in `group_by[]`; null for usage that is not Claude Tag and for Claude Tag usage that is not attributed to a single user (for example `monitoring`, and `proactive` usage Claude initiated), so per-user rows can sum to less than the Claude Tag total. Cannot be combined with `group_by[]=rbac_group_id` or the `rbac_group_ids[]` filter.

    - `context_window: BetaAnalyticsContextWindow or null`

      Context-window pricing tier of the usage or cost. Null unless `context_window` is in `group_by[]`; it can also be null on grouped rows with no context-window tier, such as code execution.

      - `"0-200k"`

      - `"200k-1M"`

    - `cost_type: BetaAnalyticsGroupedCostType or null`

      Cost component breakdown; null when returning the combined total.

      - `"code_execution"`

      - `"session_usage"`

      - `"tokens"`

      - `"web_search"`

    - `deployment_id: string or null`

      Deployment that started the Claude Managed Agents session. Populated only when `deployment_id` is in `group_by[]`; null for usage outside a managed session and for sessions no deployment started.

    - `environment_id: string or null`

      Claude Managed Agents environment the session ran in. Populated only when `environment_id` is in `group_by[]`; null for usage outside a managed session.

    - `inference_geo: BetaAnalyticsUsageCostInferenceGeo or null`

      Inference region of the usage or cost. Null unless `inference_geo` is in `group_by[]`; it can also be null on grouped rows where the region is not set (the rows that `inference_geos[]=not_available` matches).

      - `"global"`

      - `"us"`

    - `model: string or null`

      Model that produced the usage or cost, as a model name in the form the `models[]` filter accepts (for example, `claude-opus-5-5`). Null unless `model` is in `group_by[]`; it can also be null on grouped rows whose usage or cost is not attributed to a specific model, such as code execution or some flat fees.

    - `organization_id: string or null`

      UUID of the child organization the usage belongs to, on a parent organization's report across its children. Null unless `organization_id` is in `group_by[]`.

    - `product: string or null`

      Product surface that produced the usage or cost. Null unless product is in `group_by[]`; it can also be null on grouped rows whose usage cannot be attributed to a known surface. Values include `chat`, `claude_code`, `cowork`, `office_agent`, `claude_in_chrome`, `claude_design`, `claude_tag`, `chat_cowork_unified`, `claude_meetings`, and `science`. `claude_tag` is Claude Tag, the Claude product in Slack. `chat_cowork_unified` is Chat and Cowork unified, Cowork's features inside claude.ai chat: chat and Cowork usage by a member who has it turned on is reported under this value instead of `chat` or `cowork`. It is accepted as a filter only where Chat and Cowork unified is available. `claude_meetings` is work that Claude Meetings runs for the organization rather than for a user account. Some of that work is reported under `claude_code` instead, including work from before the organization's reports began to show `claude_meetings`. Other Claude Meetings usage, such as Claude using a member's connectors in a meeting, is reported as a member's own usage and not under `claude_meetings`. `science` is Claude Science. Use of the Claude Science plugin in chat and Cowork can be reported under `chat`, `cowork`, or `chat_cowork_unified` instead. `cc_security_autopatch` is work that Claude Security runs for the organization. Some unattributed usage is reported as "other".

    - `rbac_group_id: string or null`

      RBAC group (team) the usage is attributed to, in the public tagged `rbac_group_...` spelling — the same spelling the activity resources use for this key, so the same team has one id across resources and it round-trips as an `rbac_group_ids[]` filter value. Populated only when `rbac_group_id` is in `group_by[]`. Any-membership semantics: a user in several groups contributes their full usage to each of those groups' rows, so the named-group rows overlap and their sum can exceed the org total. A null value is the single unassigned row: users in no group on that (UTC) day. For the true org total, run the same query without `group_by[]`.

    - `service_tier: BetaAnalyticsServiceTier or null`

      Service tier the usage was served at. Populated only when `service_tier` is in `group_by[]`; null for usage with no service tier (for example, code execution).

      - `"batch"`

      - `"flex"`

      - `"flex_discount"`

      - `"priority"`

      - `"priority_on_demand"`

      - `"standard"`

    - `session_id: string or null`

      Claude Managed Agents session that incurred the usage. Populated only when `session_id` is in `group_by[]`; null for usage outside a managed session.

    - `slack_channel_id: string or null`

      Slack channel the usage originated from. Populated only when `slack_channel_id` is in `group_by[]`; null for usage outside Slack, for some Claude Tag usage that has no channel recorded, and for usage recorded before channel attribution was enabled.

    - `speed: BetaAnalyticsSpeed or null`

      Inference speed mode of the usage or cost: `fast` or `standard`. Null unless `speed` is in `group_by[]`.

      - `"fast"`

      - `"standard"`

    - `tags: map[map[string]] or null`

      The row's value for each tag in `group_by[]`, under its namespace, as in `{"claude_project": {"cost_code": "CC4410"}}`. A value is null for usage with no value for that key. Keys match ignoring case, so a row's key can differ in case from the key you sent. Under `claude_apps`, a value that isn't one of the key's values shows as `anthropic:unknown:<id>`, where `<id>` is the value's ID, or as `anthropic:unknown` if it has no ID. You can filter on these labels. Null unless a tag is in `group_by[]`.

    - `token_type: BetaAnalyticsTokenType or null`

      Token type when `cost_type` is `tokens`; null otherwise.

      - `"cache_creation.ephemeral_1h_input_tokens"`

      - `"cache_creation.ephemeral_5m_input_tokens"`

      - `"cache_read_input_tokens"`

      - `"output_tokens"`

      - `"uncached_input_tokens"`

    - `user_profile_id: string or null`

      User profile the usage was attributed to, as a tagged `uprof_` ID. Populated only when `user_profile_id` is in `group_by[]`; null for usage that named no profile.

    - `workspace_id: string or null`

      Workspace the usage occurred in, as a tagged workspace ID, including a Claude Platform organization's default workspace. Populated only when `workspace_id` is in `group_by[]`; null for usage in a Claude Enterprise organization's default workspace, which is its only workspace.

  - `starting_at: string`

    Start of the period this row covers (inclusive), as an RFC 3339 UTC timestamp: the start of the row's time bucket when a time-bucket width is set, otherwise the requested `starting_at` rounded down to the hour.

    format: date-time

- `data_refreshed_at: string or null`

  RFC 3339 timestamp of the export this response was served from. Null when no export yet covers any part of the requested range, in which case `data` is empty. Data beyond this watermark is incomplete; for stable results, set `ending_at` to this value or earlier. Data is typically refreshed every 4 hours. Values can be revised as late events arrive and reconciliation runs, until about 7 days after the end of the calendar month the usage falls in; for example, values for October 1 can change until about November 7.

  format: date-time

- `has_more: boolean`

  Whether another page is available. When true, pass `next_page` as the `page` parameter to fetch it.

- `next_page: string or null`

  Opaque cursor for the next page, or null when `has_more` is false. Pass it as the `page` parameter, keeping the other parameters unchanged. A cursor can expire after the underlying data refreshes; the request then returns HTTP 410 and pagination must restart from the first page.

#### Errors

Any method can also return the general [HTTP errors](https://platform.claude.com/docs/en/api/errors?sdk=http).

Each code below is the value of `error.details.error_code` in the response body.

- `cmek_key_disabled` (HTTP status 400)

  The workspace's customer-managed encryption key is disabled or revoked. Re-enable the key, then retry.

#### Example

```bash
curl -G https://api.anthropic.com/v1/organizations/analytics/cost \
    -H 'anthropic-version: 2026-10-21' \
    -H 'anthropic-beta: analytics-usage-cost-2026-08-24' \
    -H "Authorization: Bearer $ANTHROPIC_API_KEY" \
    -d 'starting_at=2026-09-01T00:00:00Z'
```

##### Response (200)

```json
{
  "data": [
    {
      "cost": {
        "amount": "41280.000000",
        "currency": "USD",
        "list_amount": "51600.000000",
        "requests": 128
      },
      "ending_at": "2026-10-01T00:00:00Z",
      "group": {
        "actor": {
          "deleted": false,
          "email_address": "user@example.com",
          "name": "Jane Doe",
          "type": "user_actor",
          "user_id": "user_01WxYzAbCdEfGhJkMnPqRsTu"
        },
        "actor_type": "user_actor",
        "agent_id": "agent_01VHd3EAGJ6PLkP9LM7DDu3f",
        "api_key_id": "apikey_01BcDeFgHjKmNpQrStUvWxYz",
        "claude_project_id": "claude_proj_01Nm7PqRsTuVwXyZaBcDeFgH",
        "claude_tag_category": "dm",
        "claude_tag_user_id": "U0123ABCDEF",
        "context_window": "0-200k",
        "cost_type": "tokens",
        "deployment_id": "depl_01JFC6ihzZHtAuyHsaENdJhY",
        "environment_id": "env_017oTjuGedHtjhJauVC5xGJD",
        "inference_geo": "global",
        "model": "claude-opus-5-5",
        "organization_id": "12345678-1234-5678-1234-567812345678",
        "product": "chat",
        "rbac_group_id": "rbac_group_012rppKaSVsmTo6NqRDXQXNF",
        "service_tier": "standard",
        "session_id": "sesn_0187kPDyNCwibNNvfaPEApCJ",
        "slack_channel_id": "C0123ABCDEF",
        "speed": "fast",
        "tags": {
          "foo": {
            "foo": "string"
          }
        },
        "token_type": "cache_creation.ephemeral_1h_input_tokens",
        "user_profile_id": "uprof_01M33NeYUQK2WV9PpYcsPHLi",
        "workspace_id": "wrkspc_01AbCdEfGhJkLmNpQrStUvWx"
      },
      "starting_at": "2026-09-01T00:00:00Z"
    }
  ],
  "data_refreshed_at": "2026-10-01T04:02:11Z",
  "has_more": true,
  "next_page": "next_page"
}
```

#### Example (Claude Platform on AWS)

```bash
curl -G https://aws-external-anthropic.$AWS_REGION.api.aws/v1/organizations/analytics/cost \
    -H 'anthropic-version: 2026-10-21' \
    -H 'anthropic-beta: analytics-usage-cost-2026-08-24' \
    --aws-sigv4 "aws:amz:$AWS_REGION:aws-external-anthropic" \
    --user "$AWS_ACCESS_KEY_ID:$AWS_SECRET_ACCESS_KEY" \
    -H "x-amz-security-token: $AWS_SESSION_TOKEN" \
    -H "anthropic-workspace-id: $ANTHROPIC_AWS_WORKSPACE_ID" \
    -d 'starting_at=2026-09-01T00:00:00Z'
```

#### Example (Google Cloud, Anthropic managed)

```bash
curl -G https://claude.googleapis.com/v1/projects/$ANTHROPIC_GOOGLE_CLOUD_PROJECT/locations/global/claudeOrganization/invoke/v1/organizations/analytics/cost \
    -H 'anthropic-version: 2026-10-21' \
    -H 'anthropic-beta: analytics-usage-cost-2026-08-24' \
    -H "Authorization: Bearer $(gcloud auth application-default print-access-token)" \
    -d 'starting_at=2026-09-01T00:00:00Z'
```

## Analytics › Usage Report

### Get Token Usage Over Time

**GET** `/v1/organizations/analytics/usage_report`

[Legacy] Get token usage over time across a date range.

Returns token usage bucketed by minute, hour, or day, optionally broken down by one or more `group_by[]` dimensions, such as product or model. Available to organizations on a Claude Enterprise plan. Requires an API key with the `read:analytics` scope.

This endpoint is one of the legacy Claude Enterprise usage and cost reports. For new integrations, use [`GET /v1/organizations/analytics/usage`](https://platform.claude.com/docs/en/api/beta/organization/analytics/usage/list?sdk=http) in the Usage and Cost Analytics API instead. To move an existing integration, see [Migrate from the Claude Enterprise usage and cost reports](https://platform.claude.com/docs/en/manage-claude/usage-cost-analytics-api?sdk=http#migrate-from-enterprise-analytics-reports).

#### Query parameters

- `starting_at: string`

  Start of range, inclusive. RFC 3339 tz-aware. Must be no earlier than 2026-01-01T00:00:00Z and, on the first page, on a UTC day no more than 456 days before the current UTC day.

  format: date-time

- `bucket_width: optional "1d" or "1h" or "1m"`

  Time bucket granularity.

  default: 1d

  - `"1d"`

  - `"1h"`

  - `"1m"`

- `"claude_tag_categories[]": optional array of BetaAnalyticsClaudeTagCategory`

  Filter to Claude Tag (Claude in Slack) usage in specific spend categories. Usage with no category never matches. Use `group_by[]=claude_tag_category` to break out per-category values.

  maxItems: 100

  - `"dm"`

  - `"engaged"`

  - `"monitoring"`

  - `"proactive"`

  - `"scheduled"`

- `"claude_tag_user_ids[]": optional array of string`

  Filter to Claude Tag (Claude in Slack) usage attributed to specific Slack users, by Slack user ID (for example `U0123ABCDEF`), not claude.ai user ID. Usage that is not Claude Tag, and Claude Tag usage not attributed to a single user, never matches. Use `group_by[]=claude_tag_user_id` to break out per-user values.

  maxItems: 100

- `"context_windows[]": optional array of BetaAnalyticsContextWindow`

  Filter to specific context-window pricing tiers. Use `group_by[]=context_window` to break out per-tier values.

  maxItems: 100

  - `"0-200k"`

  - `"200k-1M"`

- `ending_at: optional string`

  End of range, exclusive. When omitted, defaults to the earlier of now and `starting_at` + 31 days. The range may span at most 31 days. A `starting_at` or `ending_at` in the last second of a minute, such as 23:59:59, counts as the start of the next minute.

  format: date-time

- `"group_by[]": optional array of "claude_tag_category" or "claude_tag_user_id" or "context_window" or 6 more`

  Dimensions to break each time bucket out by. Defaults to no grouping (one total per bucket). Each bucket reports at most its top 100 groups; a group beyond that cap has no row in that bucket (there is no remainder row), so grouped buckets are not exhaustive when a dimension has more than 100 distinct values.

  maxItems: 100

  - `"claude_tag_category"`

  - `"claude_tag_user_id"`

  - `"context_window"`

  - `"inference_geo"`

  - `"model"`

  - `"product"`

  - `"rbac_group_id"`

  - `"slack_channel_id"`

  - `"speed"`

- `"inference_geos[]": optional array of BetaAnalyticsInferenceGeoFilter`

  Filter to specific inference regions. `not_available` matches rows where the region is unset. Use `group_by[]=inference_geo` to break out per-region values.

  maxItems: 100

  - `"global"`

  - `"not_available"`

  - `"us"`

- `limit: optional number`

  Maximum number of time buckets per page. Defaults and caps vary by `bucket_width` (`1d`: default 7, max 31; `1h`: default 24, max 168; `1m`: default 60, max 256).

  minimum: 1

- `"models[]": optional array of string`

  Models to include. Defaults to all models. Use `group_by[]=model` to break out per-model values.

  maxItems: 100

- `page: optional string`

  Opaque cursor from a previous response's `next_page` field.

- `"products[]": optional array of BetaAnalyticsProductFilter`

  Product surfaces to include. Defaults to all products. Use `group_by[]=product` to break out per-product values.

  maxItems: 100

  - `"chat"`

  - `"chat_cowork_unified"`

  - `"claude-tag"`

  - `"claude_code"`

  - `"claude_design"`

  - `"claude_in_chrome"`

  - `"claude_meetings"`

  - `"cowork"`

  - `"office_agent"`

  - `"science"`

- `"rbac_group_ids[]": optional array of string`

  Filter to usage attributed to specific RBAC groups. Accepts tagged RBAC group IDs (`rbac_group_...`) or bare group UUIDs. A row matches when the user belonged to any of the listed groups on the (UTC) day the usage occurred; usage with no group attribution never matches.

  maxItems: 100

- `"slack_channel_ids[]": optional array of string`

  Filter to usage originating from specific Slack channels. Use `group_by[]=slack_channel_id` to break out per-channel values.

  maxItems: 100

- `"speeds[]": optional array of "fast" or "standard"`

  Filter to fast or standard inference mode. Use `group_by[]=speed` to break out per-mode values.

  maxItems: 100

  - `"fast"`

  - `"standard"`

- `"user_ids[]": optional array of string`

  Filter to specific users by tagged user ID.

  maxItems: 100

#### Headers

- `"anthropic-version": optional string`

  The version of the Claude API you want to use.

  Read more about versioning and our version history [here](https://platform.claude.com/docs/en/api/versioning?sdk=http).

#### Returns

- `data: array of BetaAnalyticsUsageReportTimeBucket`

  Time buckets for this page, oldest first: one per `bucket_width` interval, including intervals with no data (their `results` list is empty). A page holds at most `limit` buckets.

  - `ending_at: string`

    End of the time bucket (exclusive) in RFC 3339 format.

    format: date-time

  - `results: array of BetaAnalyticsUsageBucketedResult`

    Rows for this time bucket. Empty when the bucket has no data; otherwise a single combined row when `group_by[]` is omitted, or one row per group (subject to the per-bucket group cap described on the `group_by[]` parameter).

    - `cache_creation: BetaCacheCreation`

      The number of input tokens for cache creation.

      - `ephemeral_1h_input_tokens: number`

        The number of input tokens used to create the 1 hour cache entry.

        default: 0, minimum: 0

      - `ephemeral_5m_input_tokens: number`

        The number of input tokens used to create the 5 minute cache entry.

        default: 0, minimum: 0

    - `cache_read_input_tokens: number`

      The number of input tokens read from the cache.

    - `claude_tag_category: BetaAnalyticsClaudeTagCategory or null`

      Claude Tag (Claude in Slack) spend category: `engaged` (a person addressed Claude in a channel or thread), `proactive` (Claude responded without being addressed), `scheduled` (a scheduled routine ran), `monitoring` (Claude watching a channel it was asked to monitor), or `dm` (direct messages with Claude). Populated only when `claude_tag_category` is in `group_by[]`; null for usage that is not Claude Tag. New categories may be added over time.

      - `"dm"`

      - `"engaged"`

      - `"monitoring"`

      - `"proactive"`

      - `"scheduled"`

    - `claude_tag_user_id: string or null`

      Slack user ID (for example `U0123ABCDEF`) of the member the Claude Tag (Claude in Slack) usage is attributed to, not a claude.ai user ID. Populated only when `claude_tag_user_id` is in `group_by[]`; null for usage that is not Claude Tag and for Claude Tag usage that is not attributed to a single user (for example `monitoring`, and `proactive` usage Claude initiated), so per-user rows can sum to less than the Claude Tag total. Cannot be combined with `group_by[]=rbac_group_id` or the `rbac_group_ids[]` filter.

    - `context_window: BetaAnalyticsContextWindow or null`

      Context-window pricing tier of the usage or cost. Null unless `context_window` is in `group_by[]`; it can also be null on grouped rows with no context-window tier, such as code execution.

      - `"0-200k"`

      - `"200k-1M"`

    - `inference_geo: "global" or "us" or null`

      Inference region of the usage or cost. Null unless `inference_geo` is in `group_by[]`; it can also be null on grouped rows where the region is not set (the rows that `inference_geos[]=not_available` matches).

      - `"global"`

      - `"us"`

    - `model: string or null`

      Model that produced the usage or cost, as a model name in the form the `models[]` filter accepts (for example, `claude-opus-5-5`). Null unless `model` is in `group_by[]`; it can also be null on grouped rows whose usage or cost is not attributed to a specific model, such as code execution or some flat fees.

    - `output_tokens: number`

      The number of output tokens generated.

    - `product: string or null`

      Product surface that produced the usage or cost. Null unless product is in `group_by[]`; it can also be null on grouped rows whose usage cannot be attributed to a known surface. Values include `chat`, `claude_code`, `cowork`, `office_agent`, `claude_in_chrome`, `claude_design`, `claude-tag`, `chat_cowork_unified`, `claude_meetings`, and `science`. `claude-tag` is Claude Tag, the Claude product in Slack. `chat_cowork_unified` is Chat and Cowork unified, Cowork's features inside claude.ai chat: chat and Cowork usage by a member who has it turned on is reported under this value instead of `chat` or `cowork`. It is accepted as a filter only where Chat and Cowork unified is available. `claude_meetings` is work that Claude Meetings runs for the organization rather than for a user account. Some of that work is reported under `claude_code` instead, including work from before the organization's reports began to show `claude_meetings`. Other Claude Meetings usage, such as Claude using a member's connectors in a meeting, is reported as a member's own usage and not under `claude_meetings`. `science` is Claude Science. Use of the Claude Science plugin in chat and Cowork can be reported under `chat`, `cowork`, or `chat_cowork_unified` instead. `cc_security_autopatch` is work that Claude Security runs for the organization. Some unattributed usage is reported as "other".

    - `rbac_group_id: string or null`

      RBAC group (team) the usage is attributed to, in the public tagged `rbac_group_...` spelling — the same spelling the activity resources use for this key, so the same team has one id across resources and it round-trips as an `rbac_group_ids[]` filter value. Populated only when `rbac_group_id` is in `group_by[]`. Any-membership semantics: a user in several groups contributes their full usage to each of those groups' rows, so the named-group rows overlap and their sum can exceed the org total. A null value is the single unassigned row: users in no group on that (UTC) day. For the true org total, run the same query without `group_by[]`.

    - `requests: number or null`

      Number of API requests in this row's scope. For sandbox / code-execution events, this counts execution spans rather than HTTP requests (these rows surface with `product: null`).

    - `server_tool_use: BetaAnalyticsServerToolUse`

      Server-side tool usage metrics.

      - `web_search_requests: number`

        The number of web search requests made.

    - `slack_channel_id: string or null`

      Slack channel the usage originated from. Populated only when `slack_channel_id` is in `group_by[]`; null for usage outside Slack, for some Claude Tag usage that has no channel recorded, and for usage recorded before channel attribution was enabled.

    - `speed: "fast" or "standard" or null`

      Inference speed mode of the usage or cost: `fast` or `standard`. Null unless `speed` is in `group_by[]`.

      - `"fast"`

      - `"standard"`

    - `uncached_input_tokens: number`

      The number of uncached input tokens processed.

  - `starting_at: string`

    Start of the time bucket (inclusive) in RFC 3339 format.

    format: date-time

- `data_refreshed_at: string or null`

  RFC 3339 timestamp of the newest data refresh this request reads, determined when the first page is served. Later pages return the same value unless the first page returned null. Null when no export yet covers any part of the requested range, in which case every bucket's `results` list is empty. Buckets beyond this watermark are incomplete; for stable results, set `ending_at` to this value or earlier. Data is typically refreshed every 4 hours. Values can be revised as late events arrive and reconciliation runs, until about 7 days after the end of the calendar month the usage falls in; for example, values for October 1 can change until about November 7.

  format: date-time

- `has_more: boolean`

  Whether another page is available. When true, pass `next_page` as the `page` parameter to fetch it.

- `next_page: string or null`

  Opaque cursor for the next page, or null when `has_more` is false. Pass it as the `page` parameter, keeping the other parameters unchanged. A cursor can expire after the underlying data refreshes; the request then returns HTTP 410 and pagination must restart from the first page.

- `organization_id: string`

  ID of the Organization.

#### Example

```bash
curl -G https://api.anthropic.com/v1/organizations/analytics/usage_report \
    -H 'anthropic-version: 2026-10-21' \
    -H "Authorization: Bearer $ANTHROPIC_API_KEY" \
    -d 'starting_at=2026-09-01T00:00:00Z'
```

##### Response (200)

```json
{
  "data": [
    {
      "ending_at": "2019-12-27T18:11:19.117Z",
      "results": [
        {
          "cache_creation": {
            "ephemeral_1h_input_tokens": 0,
            "ephemeral_5m_input_tokens": 0
          },
          "cache_read_input_tokens": 0,
          "claude_tag_category": "dm",
          "claude_tag_user_id": "U0123ABCDEF",
          "context_window": "0-200k",
          "inference_geo": "global",
          "model": "claude-opus-5-5",
          "output_tokens": 0,
          "product": "chat",
          "rbac_group_id": "rbac_group_012rppKaSVsmTo6NqRDXQXNF",
          "requests": 0,
          "server_tool_use": {
            "web_search_requests": 10
          },
          "slack_channel_id": "C0123ABCDEF",
          "speed": "fast",
          "uncached_input_tokens": 0
        }
      ],
      "starting_at": "2019-12-27T18:11:19.117Z"
    }
  ],
  "data_refreshed_at": "2019-12-27T18:11:19.117Z",
  "has_more": true,
  "next_page": "next_page",
  "organization_id": "org_013FP9SaFPBg7Kw7fetjn6cF"
}
```

## Analytics › User Usage Report

### Get Per-User Token Usage

**GET** `/v1/organizations/analytics/user_usage_report`

[Legacy] Get per-user token usage across a date range.

Returns usage per user, ranked by the chosen token metric; `group_by[]` or `bucket_width` splits a user across several rows. Use this to see which users consume the most tokens. Only usage attributed to a user account is included, so usage with no user account, such as Code Review usage and Claude Tag usage in Slack channels, is left out. Claude Tag one-to-one direct messages are included, with product `claude-tag`, only for members who have connected a Claude account. To see all usage by product, call `GET /v1/organizations/analytics/usage_report` with `group_by[]=product`. Available to organizations on a Claude Enterprise plan. Requires an API key with the `read:analytics` scope.

This endpoint is one of the legacy Claude Enterprise usage and cost reports. For new integrations, use [`GET /v1/organizations/analytics/usage`](https://platform.claude.com/docs/en/api/beta/organization/analytics/usage/list?sdk=http) in the Usage and Cost Analytics API instead. To move an existing integration, see [Migrate from the Claude Enterprise usage and cost reports](https://platform.claude.com/docs/en/manage-claude/usage-cost-analytics-api?sdk=http#migrate-from-enterprise-analytics-reports).

#### Query parameters

- `starting_at: string`

  Start of range, inclusive. RFC 3339 tz-aware. Must be no earlier than 2026-01-01T00:00:00Z and, on the first page, on a UTC day no more than 456 days before the current UTC day.

  format: date-time

- `bucket_width: optional "1d" or "1h" or "1m"`

  Time-bucket granularity. When set, each row's `starting_at` and `ending_at` are populated and one actor may span several rows (one per time bucket with usage). The time bucket counts toward `limit`, so one page can return multiple rows for the same actor. `ending_at` is required when `bucket_width` is set, and with `bucket_width="1m"` the range may span at most 24 hours. When omitted, each row aggregates the requested range with `starting_at` and `ending_at` each rounded down to the hour.

  - `"1d"`

  - `"1h"`

  - `"1m"`

- `"claude_tag_categories[]": optional array of BetaAnalyticsClaudeTagCategory`

  Filter to Claude Tag (Claude in Slack) usage in specific spend categories. Usage with no category never matches. Use `group_by[]=claude_tag_category` to break out per-category values.

  maxItems: 100

  - `"dm"`

  - `"engaged"`

  - `"monitoring"`

  - `"proactive"`

  - `"scheduled"`

- `"claude_tag_user_ids[]": optional array of string`

  Filter to Claude Tag (Claude in Slack) usage attributed to specific Slack users, by Slack user ID (for example `U0123ABCDEF`), not claude.ai user ID. Usage that is not Claude Tag, and Claude Tag usage not attributed to a single user, never matches. Use `group_by[]=claude_tag_user_id` to break out per-user values.

  maxItems: 100

- `"context_windows[]": optional array of BetaAnalyticsContextWindow`

  Filter to specific context-window pricing tiers. Use `group_by[]=context_window` to break out per-tier values.

  maxItems: 100

  - `"0-200k"`

  - `"200k-1M"`

- `ending_at: optional string`

  End of range, exclusive. When omitted, defaults to the earlier of now and `starting_at` + 31 days. The range may span at most 31 days. A `starting_at` or `ending_at` in the last second of a minute, such as 23:59:59, counts as the start of the next minute.

  format: date-time

- `exclude_deleted_users: optional boolean`

  If true, omit rows for users who are deleted (`deleted: true`). A page may contain fewer than `limit` rows; use `has_more` and `next_page` to paginate as usual.

  default: false

- `"group_by[]": optional array of "claude_tag_category" or "claude_tag_user_id" or "context_window" or 6 more`

  Break each actor's row out by the given dimensions. Accepts the same values as the bucketed `/usage_report` endpoint. `limit` bounds (actor × time bucket × dimension) rows — with dimensions or `bucket_width` present, one actor may span several rows.

  maxItems: 100

  - `"claude_tag_category"`

  - `"claude_tag_user_id"`

  - `"context_window"`

  - `"inference_geo"`

  - `"model"`

  - `"product"`

  - `"rbac_group_id"`

  - `"slack_channel_id"`

  - `"speed"`

- `"inference_geos[]": optional array of BetaAnalyticsInferenceGeoFilter`

  Filter to specific inference regions. `not_available` matches rows where the region is unset. Use `group_by[]=inference_geo` to break out per-region values.

  maxItems: 100

  - `"global"`

  - `"not_available"`

  - `"us"`

- `limit: optional number`

  Number of rows per page (1-1000, default 20). One row per actor unless `group_by[]` or `bucket_width` splits an actor across rows; `cost_type`/`token_type` fan-out rows (cost endpoint only) are the exception — they do not count toward this limit, so `data` can exceed it.

  default: 20, minimum: 1, maximum: 1000

- `"models[]": optional array of string`

  Models to include. Defaults to all models. Use `group_by[]=model` to break out per-model values.

  maxItems: 100

- `order: optional "asc" or "desc"`

  Sort direction. Defaults to `desc`.

  default: desc

  - `"asc"`

  - `"desc"`

- `order_by: optional "output_tokens" or "requests" or "total_tokens" or "uncached_input_tokens"`

  Metric to rank actors by. Defaults to `total_tokens`.

  default: total_tokens

  - `"output_tokens"`

  - `"requests"`

  - `"total_tokens"`

  - `"uncached_input_tokens"`

- `page: optional string`

  Opaque cursor from a previous response's `next_page` field.

- `"products[]": optional array of BetaAnalyticsProductFilter`

  Product surfaces to include. Defaults to all products.

  maxItems: 100

  - `"chat"`

  - `"chat_cowork_unified"`

  - `"claude-tag"`

  - `"claude_code"`

  - `"claude_design"`

  - `"claude_in_chrome"`

  - `"claude_meetings"`

  - `"cowork"`

  - `"office_agent"`

  - `"science"`

- `"rbac_group_ids[]": optional array of string`

  Filter to usage attributed to specific RBAC groups. Accepts tagged RBAC group IDs (`rbac_group_...`) or bare group UUIDs. A row matches when the user belonged to any of the listed groups on the (UTC) day the usage occurred; usage with no group attribution never matches.

  maxItems: 100

- `"slack_channel_ids[]": optional array of string`

  Filter to usage originating from specific Slack channels. Use `group_by[]=slack_channel_id` to break out per-channel values.

  maxItems: 100

- `"speeds[]": optional array of "fast" or "standard"`

  Filter to fast or standard inference mode. Use `group_by[]=speed` to break out per-mode values.

  maxItems: 100

  - `"fast"`

  - `"standard"`

- `"user_ids[]": optional array of string`

  Filter to specific users by tagged user ID.

  maxItems: 100

#### Headers

- `"anthropic-version": optional string`

  The version of the Claude API you want to use.

  Read more about versioning and our version history [here](https://platform.claude.com/docs/en/api/versioning?sdk=http).

#### Returns

- `data: array of BetaAnalyticsUsageUsersItem`

  Rows for this page, ranked by `order_by` in the `order` direction. One row per user, or several per user when `group_by[]` or `bucket_width` breaks that user's usage or cost out across rows. Rows split out by `cost_type` or `token_type` (cost endpoint only) stay adjacent and are ranked as one unit.

  - `actor: BetaAnalyticsUserActor`

    The user this row's usage or cost is attributed to. Always a `user_actor`.

    - `BetaAnalyticsUserActor object`

      - `type: "user_actor"`

        Actor type. Always `"user_actor"`.

      - `deleted: boolean`

        True when the account has been deleted, or when the user is no longer a member of the organization or its associated organizations (for example, their membership was removed or they were deprovisioned via your identity provider). `email_address` and `name` follow the rules described on those fields. The `user_id` is still populated for reconciliation.

      - `email_address: string or null`

        The user's email address, including for most users who are no longer members of the organization or its associated organizations. Null when the account has been deleted and for system-minted service accounts, which have no person's mailbox behind them (check `name`). Can also be withheld (null) for a user who is no longer a member.

      - `name: string or null`

        The user's full name. Null when the user has not set a name. Returns `"Deleted User"` when the account itself has been deleted, or when the user is no longer a member of the organization or its associated organizations and the organization has chosen to hide the names of removed users. Otherwise, the name stays populated for removed users, unless `email_address` is withheld. The name is then null too. Rows for system-minted service accounts render the service name (for example, `"Claude Security"`) or null.

      - `user_id: string`

        Tagged user ID.

  - `cache_creation: BetaCacheCreation`

    The number of input tokens for cache creation.

    - `ephemeral_1h_input_tokens: number`

      The number of input tokens used to create the 1 hour cache entry.

      default: 0, minimum: 0

    - `ephemeral_5m_input_tokens: number`

      The number of input tokens used to create the 5 minute cache entry.

      default: 0, minimum: 0

  - `cache_read_input_tokens: number`

    The number of input tokens read from the cache.

  - `claude_tag_category: BetaAnalyticsClaudeTagCategory or null`

    Claude Tag (Claude in Slack) spend category: `engaged` (a person addressed Claude in a channel or thread), `proactive` (Claude responded without being addressed), `scheduled` (a scheduled routine ran), `monitoring` (Claude watching a channel it was asked to monitor), or `dm` (direct messages with Claude). Populated only when `claude_tag_category` is in `group_by[]`; null for usage that is not Claude Tag. New categories may be added over time.

    - `"dm"`

    - `"engaged"`

    - `"monitoring"`

    - `"proactive"`

    - `"scheduled"`

  - `claude_tag_user_id: string or null`

    Slack user ID (for example `U0123ABCDEF`) of the member the Claude Tag (Claude in Slack) usage is attributed to, not a claude.ai user ID. Populated only when `claude_tag_user_id` is in `group_by[]`; null for usage that is not Claude Tag and for Claude Tag usage that is not attributed to a single user (for example `monitoring`, and `proactive` usage Claude initiated), so per-user rows can sum to less than the Claude Tag total. Cannot be combined with `group_by[]=rbac_group_id` or the `rbac_group_ids[]` filter.

  - `context_window: BetaAnalyticsContextWindow or null`

    Context-window pricing tier of the usage or cost. Null unless `context_window` is in `group_by[]`; it can also be null on grouped rows with no context-window tier, such as code execution.

    - `"0-200k"`

    - `"200k-1M"`

  - `ending_at: string or null`

    End of the row's UTC time bucket (exclusive), as an RFC 3339 timestamp; equal to `starting_at` plus one `bucket_width`. Null unless `bucket_width` is set.

    format: date-time

  - `inference_geo: "global" or "us" or null`

    Inference region of the usage or cost. Null unless `inference_geo` is in `group_by[]`; it can also be null on grouped rows where the region is not set (the rows that `inference_geos[]=not_available` matches).

    - `"global"`

    - `"us"`

  - `model: string or null`

    Model that produced the usage or cost, as a model name in the form the `models[]` filter accepts (for example, `claude-opus-5-5`). Null unless `model` is in `group_by[]`; it can also be null on grouped rows whose usage or cost is not attributed to a specific model, such as code execution or some flat fees.

  - `output_tokens: number`

    The number of output tokens generated.

  - `product: string or null`

    Product surface that produced the usage or cost. Null unless product is in `group_by[]`; it can also be null on grouped rows whose usage cannot be attributed to a known surface. Values include `chat`, `claude_code`, `cowork`, `office_agent`, `claude_in_chrome`, `claude_design`, `claude-tag`, `chat_cowork_unified`, `claude_meetings`, and `science`. `claude-tag` is Claude Tag, the Claude product in Slack. `chat_cowork_unified` is Chat and Cowork unified, Cowork's features inside claude.ai chat: chat and Cowork usage by a member who has it turned on is reported under this value instead of `chat` or `cowork`. It is accepted as a filter only where Chat and Cowork unified is available. `claude_meetings` is work that Claude Meetings runs for the organization rather than for a user account. Some of that work is reported under `claude_code` instead, including work from before the organization's reports began to show `claude_meetings`. Other Claude Meetings usage, such as Claude using a member's connectors in a meeting, is reported as a member's own usage and not under `claude_meetings`. `science` is Claude Science. Use of the Claude Science plugin in chat and Cowork can be reported under `chat`, `cowork`, or `chat_cowork_unified` instead. `cc_security_autopatch` is work that Claude Security runs for the organization. Some unattributed usage is reported as "other".

  - `rbac_group_id: string or null`

    RBAC group (team) the usage is attributed to, in the public tagged `rbac_group_...` spelling — the same spelling the activity resources use for this key, so the same team has one id across resources and it round-trips as an `rbac_group_ids[]` filter value. Populated only when `rbac_group_id` is in `group_by[]`. Any-membership semantics: a user in several groups contributes their full usage to each of those groups' rows, so the named-group rows overlap and their sum can exceed the org total. A null value is the single unassigned row: users in no group on that (UTC) day. For the true org total, run the same query without `group_by[]`.

  - `requests: number or null`

    Number of API requests in this row's scope. For sandbox / code-execution events, this counts execution spans rather than HTTP requests (these rows surface with `product: null`).

  - `server_tool_use: BetaAnalyticsServerToolUse`

    Server-side tool usage metrics.

    - `web_search_requests: number`

      The number of web search requests made.

  - `slack_channel_id: string or null`

    Slack channel the usage originated from. Populated only when `slack_channel_id` is in `group_by[]`; null for usage outside Slack, for some Claude Tag usage that has no channel recorded, and for usage recorded before channel attribution was enabled.

  - `speed: "fast" or "standard" or null`

    Inference speed mode of the usage or cost: `fast` or `standard`. Null unless `speed` is in `group_by[]`.

    - `"fast"`

    - `"standard"`

  - `starting_at: string or null`

    Start of the row's UTC time bucket (inclusive), as an RFC 3339 timestamp. Null unless `bucket_width` is set; without `bucket_width`, each row aggregates the requested range with `starting_at` and `ending_at` each rounded down to the hour.

    format: date-time

  - `total_tokens: number`

    Total token count across all token types. This is the value the default `order_by` (`total_tokens`) sorts on.

  - `uncached_input_tokens: number`

    The number of uncached input tokens processed.

- `data_refreshed_at: string or null`

  RFC 3339 timestamp of the export this response was served from. Null when no export yet covers any part of the requested range, in which case `data` is empty. Data beyond this watermark is incomplete; for stable results, set `ending_at` to this value or earlier. Data is typically refreshed every 4 hours. Values can be revised as late events arrive and reconciliation runs, until about 7 days after the end of the calendar month the usage falls in; for example, values for October 1 can change until about November 7.

  format: date-time

- `has_more: boolean`

  Whether another page is available. When true, pass `next_page` as the `page` parameter to fetch it.

- `next_page: string or null`

  Opaque cursor for the next page, or null when `has_more` is false. Pass it as the `page` parameter, keeping the other parameters unchanged. A cursor can expire after the underlying data refreshes; the request then returns HTTP 410 and pagination must restart from the first page.

- `organization_id: string`

  ID of the Organization.

#### Example

```bash
curl -G https://api.anthropic.com/v1/organizations/analytics/user_usage_report \
    -H 'anthropic-version: 2026-10-21' \
    -H "Authorization: Bearer $ANTHROPIC_API_KEY" \
    -d 'starting_at=2026-09-01T00:00:00Z'
```

##### Response (200)

```json
{
  "data": [
    {
      "actor": {
        "deleted": true,
        "email_address": "jane@example.com",
        "name": "Jane Smith",
        "type": "user_actor",
        "user_id": "user_01AbCdEfGhIjKlMnOpQrSt"
      },
      "cache_creation": {
        "ephemeral_1h_input_tokens": 0,
        "ephemeral_5m_input_tokens": 0
      },
      "cache_read_input_tokens": 3200000,
      "claude_tag_category": "dm",
      "claude_tag_user_id": "U0123ABCDEF",
      "context_window": "0-200k",
      "ending_at": "2019-12-27T18:11:19.117Z",
      "inference_geo": "global",
      "model": "claude-opus-5-5",
      "output_tokens": 891000,
      "product": "chat",
      "rbac_group_id": "rbac_group_012rppKaSVsmTo6NqRDXQXNF",
      "requests": 128,
      "server_tool_use": {
        "web_search_requests": 10
      },
      "slack_channel_id": "C0123ABCDEF",
      "speed": "fast",
      "starting_at": "2019-12-27T18:11:19.117Z",
      "total_tokens": 5377000,
      "uncached_input_tokens": 1284500
    }
  ],
  "data_refreshed_at": "2019-12-27T18:11:19.117Z",
  "has_more": true,
  "next_page": "next_page",
  "organization_id": "org_013FP9SaFPBg7Kw7fetjn6cF"
}
```

## Analytics › Cost Report

### Get Cost Over Time

**GET** `/v1/organizations/analytics/cost_report`

[Legacy] Get cost in USD over time across a date range.

Returns cost bucketed by minute, hour, or day, optionally broken down by one or more `group_by[]` dimensions, such as model or cost type. Available to organizations on a Claude Enterprise plan. Requires an API key with the `read:analytics` scope.

This endpoint is one of the legacy Claude Enterprise usage and cost reports. For new integrations, use [`GET /v1/organizations/analytics/cost`](https://platform.claude.com/docs/en/api/beta/organization/analytics/cost/list?sdk=http) in the Usage and Cost Analytics API instead. To move an existing integration, see [Migrate from the Claude Enterprise usage and cost reports](https://platform.claude.com/docs/en/manage-claude/usage-cost-analytics-api?sdk=http#migrate-from-enterprise-analytics-reports).

#### Query parameters

- `starting_at: string`

  Start of range, inclusive. RFC 3339 tz-aware. Must be no earlier than 2026-01-01T00:00:00Z and, on the first page, on a UTC day no more than 456 days before the current UTC day.

  format: date-time

- `bucket_width: optional "1d" or "1h" or "1m"`

  Time bucket granularity.

  default: 1d

  - `"1d"`

  - `"1h"`

  - `"1m"`

- `"claude_tag_categories[]": optional array of BetaAnalyticsClaudeTagCategory`

  Filter to Claude Tag (Claude in Slack) usage in specific spend categories. Usage with no category never matches. Use `group_by[]=claude_tag_category` to break out per-category values.

  maxItems: 100

  - `"dm"`

  - `"engaged"`

  - `"monitoring"`

  - `"proactive"`

  - `"scheduled"`

- `"claude_tag_user_ids[]": optional array of string`

  Filter to Claude Tag (Claude in Slack) usage attributed to specific Slack users, by Slack user ID (for example `U0123ABCDEF`), not claude.ai user ID. Usage that is not Claude Tag, and Claude Tag usage not attributed to a single user, never matches. Use `group_by[]=claude_tag_user_id` to break out per-user values.

  maxItems: 100

- `"context_windows[]": optional array of BetaAnalyticsContextWindow`

  Filter to specific context-window pricing tiers. Use `group_by[]=context_window` to break out per-tier values.

  maxItems: 100

  - `"0-200k"`

  - `"200k-1M"`

- `ending_at: optional string`

  End of range, exclusive. When omitted, defaults to the earlier of now and `starting_at` + 31 days. The range may span at most 31 days. A `starting_at` or `ending_at` in the last second of a minute, such as 23:59:59, counts as the start of the next minute.

  format: date-time

- `"group_by[]": optional array of "claude_tag_category" or "claude_tag_user_id" or "context_window" or 8 more`

  Dimensions to break each time bucket out by. Defaults to no grouping (one total per bucket). Each bucket reports at most its top 100 groups; a group beyond that cap has no row in that bucket (there is no remainder row), so grouped buckets are not exhaustive when a dimension has more than 100 distinct values.

  maxItems: 100

  - `"claude_tag_category"`

  - `"claude_tag_user_id"`

  - `"context_window"`

  - `"cost_type"`

  - `"inference_geo"`

  - `"model"`

  - `"product"`

  - `"rbac_group_id"`

  - `"slack_channel_id"`

  - `"speed"`

  - `"token_type"`

- `"inference_geos[]": optional array of BetaAnalyticsInferenceGeoFilter`

  Filter to specific inference regions. `not_available` matches rows where the region is unset. Use `group_by[]=inference_geo` to break out per-region values.

  maxItems: 100

  - `"global"`

  - `"not_available"`

  - `"us"`

- `limit: optional number`

  Maximum number of time buckets per page. Defaults and caps vary by `bucket_width` (`1d`: default 7, max 31; `1h`: default 24, max 168; `1m`: default 60, max 256).

  minimum: 1

- `"models[]": optional array of string`

  Models to include. Defaults to all models. Use `group_by[]=model` to break out per-model values.

  maxItems: 100

- `page: optional string`

  Opaque cursor from a previous response's `next_page` field.

- `"products[]": optional array of BetaAnalyticsProductFilter`

  Product surfaces to include. Defaults to all products. Use `group_by[]=product` to break out per-product values.

  maxItems: 100

  - `"chat"`

  - `"chat_cowork_unified"`

  - `"claude-tag"`

  - `"claude_code"`

  - `"claude_design"`

  - `"claude_in_chrome"`

  - `"claude_meetings"`

  - `"cowork"`

  - `"office_agent"`

  - `"science"`

- `"rbac_group_ids[]": optional array of string`

  Filter to usage attributed to specific RBAC groups. Accepts tagged RBAC group IDs (`rbac_group_...`) or bare group UUIDs. A row matches when the user belonged to any of the listed groups on the (UTC) day the usage occurred; usage with no group attribution never matches.

  maxItems: 100

- `"slack_channel_ids[]": optional array of string`

  Filter to usage originating from specific Slack channels. Use `group_by[]=slack_channel_id` to break out per-channel values.

  maxItems: 100

- `"speeds[]": optional array of "fast" or "standard"`

  Filter to fast or standard inference mode. Use `group_by[]=speed` to break out per-mode values.

  maxItems: 100

  - `"fast"`

  - `"standard"`

- `"user_ids[]": optional array of string`

  Filter to specific users by tagged user ID.

  maxItems: 100

#### Headers

- `"anthropic-version": optional string`

  The version of the Claude API you want to use.

  Read more about versioning and our version history [here](https://platform.claude.com/docs/en/api/versioning?sdk=http).

#### Returns

- `data: array of BetaAnalyticsCostReportTimeBucket`

  Time buckets for this page, oldest first: one per `bucket_width` interval, including intervals with no data (their `results` list is empty). A page holds at most `limit` buckets.

  - `ending_at: string`

    End of the time bucket (exclusive) in RFC 3339 format.

    format: date-time

  - `results: array of BetaAnalyticsCostBucketedResult`

    Rows for this time bucket. Empty when the bucket has no data; otherwise a single combined row when `group_by[]` is omitted, or one row per group (subject to the per-bucket group cap described on the `group_by[]` parameter).

    - `amount: string`

      Amount (post-discount, pre-credit) in fractional cents.

    - `claude_tag_category: BetaAnalyticsClaudeTagCategory or null`

      Claude Tag (Claude in Slack) spend category: `engaged` (a person addressed Claude in a channel or thread), `proactive` (Claude responded without being addressed), `scheduled` (a scheduled routine ran), `monitoring` (Claude watching a channel it was asked to monitor), or `dm` (direct messages with Claude). Populated only when `claude_tag_category` is in `group_by[]`; null for usage that is not Claude Tag. New categories may be added over time.

      - `"dm"`

      - `"engaged"`

      - `"monitoring"`

      - `"proactive"`

      - `"scheduled"`

    - `claude_tag_user_id: string or null`

      Slack user ID (for example `U0123ABCDEF`) of the member the Claude Tag (Claude in Slack) usage is attributed to, not a claude.ai user ID. Populated only when `claude_tag_user_id` is in `group_by[]`; null for usage that is not Claude Tag and for Claude Tag usage that is not attributed to a single user (for example `monitoring`, and `proactive` usage Claude initiated), so per-user rows can sum to less than the Claude Tag total. Cannot be combined with `group_by[]=rbac_group_id` or the `rbac_group_ids[]` filter.

    - `context_window: BetaAnalyticsContextWindow or null`

      Context-window pricing tier of the usage or cost. Null unless `context_window` is in `group_by[]`; it can also be null on grouped rows with no context-window tier, such as code execution.

      - `"0-200k"`

      - `"200k-1M"`

    - `cost_type: BetaAnalyticsCostType or null`

      Cost component when `group_by[]=cost_type`; null otherwise (amount is the combined total).

      - `"code_execution"`

      - `"tokens"`

      - `"web_search"`

    - `currency: string`

      Currency code for the cost amount. Currently always `"USD"`.

      default: USD

    - `inference_geo: "global" or "us" or null`

      Inference region of the usage or cost. Null unless `inference_geo` is in `group_by[]`; it can also be null on grouped rows where the region is not set (the rows that `inference_geos[]=not_available` matches).

      - `"global"`

      - `"us"`

    - `list_amount: string`

      List-price amount (pre-discount) in fractional cents.

    - `model: string or null`

      Model that produced the usage or cost, as a model name in the form the `models[]` filter accepts (for example, `claude-opus-5-5`). Null unless `model` is in `group_by[]`; it can also be null on grouped rows whose usage or cost is not attributed to a specific model, such as code execution or some flat fees.

    - `product: string or null`

      Product surface that produced the usage or cost. Null unless product is in `group_by[]`; it can also be null on grouped rows whose usage cannot be attributed to a known surface. Values include `chat`, `claude_code`, `cowork`, `office_agent`, `claude_in_chrome`, `claude_design`, `claude-tag`, `chat_cowork_unified`, `claude_meetings`, and `science`. `claude-tag` is Claude Tag, the Claude product in Slack. `chat_cowork_unified` is Chat and Cowork unified, Cowork's features inside claude.ai chat: chat and Cowork usage by a member who has it turned on is reported under this value instead of `chat` or `cowork`. It is accepted as a filter only where Chat and Cowork unified is available. `claude_meetings` is work that Claude Meetings runs for the organization rather than for a user account. Some of that work is reported under `claude_code` instead, including work from before the organization's reports began to show `claude_meetings`. Other Claude Meetings usage, such as Claude using a member's connectors in a meeting, is reported as a member's own usage and not under `claude_meetings`. `science` is Claude Science. Use of the Claude Science plugin in chat and Cowork can be reported under `chat`, `cowork`, or `chat_cowork_unified` instead. `cc_security_autopatch` is work that Claude Security runs for the organization. Some unattributed usage is reported as "other".

    - `rbac_group_id: string or null`

      RBAC group (team) the usage is attributed to, in the public tagged `rbac_group_...` spelling — the same spelling the activity resources use for this key, so the same team has one id across resources and it round-trips as an `rbac_group_ids[]` filter value. Populated only when `rbac_group_id` is in `group_by[]`. Any-membership semantics: a user in several groups contributes their full usage to each of those groups' rows, so the named-group rows overlap and their sum can exceed the org total. A null value is the single unassigned row: users in no group on that (UTC) day. For the true org total, run the same query without `group_by[]`.

    - `requests: number or null`

      Number of API requests in this row's scope. Null when `group_by` includes `cost_type` or `token_type` (the count has no per-component attribution; read it from the ungrouped response). For sandbox / code-execution events, this counts execution spans rather than HTTP requests (these rows surface with `product: null`).

    - `slack_channel_id: string or null`

      Slack channel the usage originated from. Populated only when `slack_channel_id` is in `group_by[]`; null for usage outside Slack, for some Claude Tag usage that has no channel recorded, and for usage recorded before channel attribution was enabled.

    - `speed: "fast" or "standard" or null`

      Inference speed mode of the usage or cost: `fast` or `standard`. Null unless `speed` is in `group_by[]`.

      - `"fast"`

      - `"standard"`

    - `token_type: BetaAnalyticsTokenType or null`

      Token type when `group_by[]=token_type` and `cost_type=tokens`; null otherwise.

      - `"cache_creation.ephemeral_1h_input_tokens"`

      - `"cache_creation.ephemeral_5m_input_tokens"`

      - `"cache_read_input_tokens"`

      - `"output_tokens"`

      - `"uncached_input_tokens"`

  - `starting_at: string`

    Start of the time bucket (inclusive) in RFC 3339 format.

    format: date-time

- `data_refreshed_at: string or null`

  RFC 3339 timestamp of the newest data refresh this request reads, determined when the first page is served. Later pages return the same value unless the first page returned null. Null when no export yet covers any part of the requested range, in which case every bucket's `results` list is empty. Buckets beyond this watermark are incomplete; for stable results, set `ending_at` to this value or earlier. Data is typically refreshed every 4 hours. Values can be revised as late events arrive and reconciliation runs, until about 7 days after the end of the calendar month the usage falls in; for example, values for October 1 can change until about November 7.

  format: date-time

- `has_more: boolean`

  Whether another page is available. When true, pass `next_page` as the `page` parameter to fetch it.

- `next_page: string or null`

  Opaque cursor for the next page, or null when `has_more` is false. Pass it as the `page` parameter, keeping the other parameters unchanged. A cursor can expire after the underlying data refreshes; the request then returns HTTP 410 and pagination must restart from the first page.

- `organization_id: string`

  ID of the Organization.

#### Example

```bash
curl -G https://api.anthropic.com/v1/organizations/analytics/cost_report \
    -H 'anthropic-version: 2026-10-21' \
    -H "Authorization: Bearer $ANTHROPIC_API_KEY" \
    -d 'starting_at=2026-09-01T00:00:00Z'
```

##### Response (200)

```json
{
  "data": [
    {
      "ending_at": "2019-12-27T18:11:19.117Z",
      "results": [
        {
          "amount": "amount",
          "claude_tag_category": "dm",
          "claude_tag_user_id": "U0123ABCDEF",
          "context_window": "0-200k",
          "cost_type": "code_execution",
          "currency": "USD",
          "inference_geo": "global",
          "list_amount": "list_amount",
          "model": "claude-opus-5-5",
          "product": "chat",
          "rbac_group_id": "rbac_group_012rppKaSVsmTo6NqRDXQXNF",
          "requests": 0,
          "slack_channel_id": "C0123ABCDEF",
          "speed": "fast",
          "token_type": "cache_creation.ephemeral_1h_input_tokens"
        }
      ],
      "starting_at": "2019-12-27T18:11:19.117Z"
    }
  ],
  "data_refreshed_at": "2019-12-27T18:11:19.117Z",
  "has_more": true,
  "next_page": "next_page",
  "organization_id": "org_013FP9SaFPBg7Kw7fetjn6cF"
}
```

## Analytics › User Cost Report

### Get Per-User Cost

**GET** `/v1/organizations/analytics/user_cost_report`

[Legacy] Get per-user cost in USD across a date range.

Returns cost per user, ranked by spend; `group_by[]` or `bucket_width` splits a user across several rows. Use this to see which users account for the most cost. Only cost attributed to a user account is included, so cost with no user account, such as Code Review usage and Claude Tag usage in Slack channels, is left out. Claude Tag one-to-one direct messages are included, with product `claude-tag`, only for members who have connected a Claude account. To see all cost by product, call `GET /v1/organizations/analytics/cost_report` with `group_by[]=product`. Available to organizations on a Claude Enterprise plan. Requires an API key with the `read:analytics` scope.

This endpoint is one of the legacy Claude Enterprise usage and cost reports. For new integrations, use [`GET /v1/organizations/analytics/cost`](https://platform.claude.com/docs/en/api/beta/organization/analytics/cost/list?sdk=http) in the Usage and Cost Analytics API instead. To move an existing integration, see [Migrate from the Claude Enterprise usage and cost reports](https://platform.claude.com/docs/en/manage-claude/usage-cost-analytics-api?sdk=http#migrate-from-enterprise-analytics-reports).

#### Query parameters

- `starting_at: string`

  Start of range, inclusive. RFC 3339 tz-aware. Must be no earlier than 2026-01-01T00:00:00Z and, on the first page, on a UTC day no more than 456 days before the current UTC day.

  format: date-time

- `bucket_width: optional "1d" or "1h" or "1m"`

  Time-bucket granularity. When set, each row's `starting_at` and `ending_at` are populated and one actor may span several rows (one per time bucket with usage). The time bucket counts toward `limit`, so one page can return multiple rows for the same actor. `ending_at` is required when `bucket_width` is set, and with `bucket_width="1m"` the range may span at most 24 hours. When omitted, each row aggregates the requested range with `starting_at` and `ending_at` each rounded down to the hour.

  - `"1d"`

  - `"1h"`

  - `"1m"`

- `"claude_tag_categories[]": optional array of BetaAnalyticsClaudeTagCategory`

  Filter to Claude Tag (Claude in Slack) usage in specific spend categories. Usage with no category never matches. Use `group_by[]=claude_tag_category` to break out per-category values.

  maxItems: 100

  - `"dm"`

  - `"engaged"`

  - `"monitoring"`

  - `"proactive"`

  - `"scheduled"`

- `"claude_tag_user_ids[]": optional array of string`

  Filter to Claude Tag (Claude in Slack) usage attributed to specific Slack users, by Slack user ID (for example `U0123ABCDEF`), not claude.ai user ID. Usage that is not Claude Tag, and Claude Tag usage not attributed to a single user, never matches. Use `group_by[]=claude_tag_user_id` to break out per-user values.

  maxItems: 100

- `"context_windows[]": optional array of BetaAnalyticsContextWindow`

  Filter to specific context-window pricing tiers. Use `group_by[]=context_window` to break out per-tier values.

  maxItems: 100

  - `"0-200k"`

  - `"200k-1M"`

- `ending_at: optional string`

  End of range, exclusive. When omitted, defaults to the earlier of now and `starting_at` + 31 days. The range may span at most 31 days. A `starting_at` or `ending_at` in the last second of a minute, such as 23:59:59, counts as the start of the next minute.

  format: date-time

- `exclude_deleted_users: optional boolean`

  If true, omit rows for users who are deleted (`deleted: true`). A page may contain fewer than `limit` rows; use `has_more` and `next_page` to paginate as usual.

  default: false

- `"group_by[]": optional array of "claude_tag_category" or "claude_tag_user_id" or "context_window" or 8 more`

  Break each actor's row out by the given dimensions. Accepts the same values as the bucketed `/cost_report` endpoint. The `product`, `model`, `context_window`, `inference_geo`, and `speed` dimensions — and the time bucket, when `bucket_width` is set — count toward `limit`. `cost_type` and `token_type` do not: `cost_type` returns one row per cost component (tokens, web search, code execution); `token_type` returns one row per token type, each with `cost_type: "tokens"`; combining both returns the per-token-type rows plus the web-search and code-execution rows. A page can therefore contain more rows than `limit` when `cost_type` or `token_type` is requested.

  maxItems: 100

  - `"claude_tag_category"`

  - `"claude_tag_user_id"`

  - `"context_window"`

  - `"cost_type"`

  - `"inference_geo"`

  - `"model"`

  - `"product"`

  - `"rbac_group_id"`

  - `"slack_channel_id"`

  - `"speed"`

  - `"token_type"`

- `"inference_geos[]": optional array of BetaAnalyticsInferenceGeoFilter`

  Filter to specific inference regions. `not_available` matches rows where the region is unset. Use `group_by[]=inference_geo` to break out per-region values.

  maxItems: 100

  - `"global"`

  - `"not_available"`

  - `"us"`

- `limit: optional number`

  Number of rows per page (1-1000, default 20). One row per actor unless `group_by[]` or `bucket_width` splits an actor across rows; `cost_type`/`token_type` fan-out rows (cost endpoint only) are the exception — they do not count toward this limit, so `data` can exceed it.

  default: 20, minimum: 1, maximum: 1000

- `"models[]": optional array of string`

  Models to include. Defaults to all models. Use `group_by[]=model` to break out per-model values.

  maxItems: 100

- `order: optional "asc" or "desc"`

  Sort direction. Defaults to `desc`.

  default: desc

  - `"asc"`

  - `"desc"`

- `order_by: optional "amount" or "list_amount"`

  Metric to rank actors by. Defaults to `amount`.

  default: amount

  - `"amount"`

  - `"list_amount"`

- `page: optional string`

  Opaque cursor from a previous response's `next_page` field.

- `"products[]": optional array of BetaAnalyticsProductFilter`

  Product surfaces to include. Defaults to all products.

  maxItems: 100

  - `"chat"`

  - `"chat_cowork_unified"`

  - `"claude-tag"`

  - `"claude_code"`

  - `"claude_design"`

  - `"claude_in_chrome"`

  - `"claude_meetings"`

  - `"cowork"`

  - `"office_agent"`

  - `"science"`

- `"rbac_group_ids[]": optional array of string`

  Filter to usage attributed to specific RBAC groups. Accepts tagged RBAC group IDs (`rbac_group_...`) or bare group UUIDs. A row matches when the user belonged to any of the listed groups on the (UTC) day the usage occurred; usage with no group attribution never matches.

  maxItems: 100

- `"slack_channel_ids[]": optional array of string`

  Filter to usage originating from specific Slack channels. Use `group_by[]=slack_channel_id` to break out per-channel values.

  maxItems: 100

- `"speeds[]": optional array of "fast" or "standard"`

  Filter to fast or standard inference mode. Use `group_by[]=speed` to break out per-mode values.

  maxItems: 100

  - `"fast"`

  - `"standard"`

- `"user_ids[]": optional array of string`

  Filter to specific users by tagged user ID.

  maxItems: 100

#### Headers

- `"anthropic-version": optional string`

  The version of the Claude API you want to use.

  Read more about versioning and our version history [here](https://platform.claude.com/docs/en/api/versioning?sdk=http).

#### Returns

- `data: array of BetaAnalyticsCostUsersItem`

  Rows for this page, ranked by `order_by` in the `order` direction. One row per user, or several per user when `group_by[]` or `bucket_width` breaks that user's usage or cost out across rows. Rows split out by `cost_type` or `token_type` (cost endpoint only) stay adjacent and are ranked as one unit.

  - `actor: BetaAnalyticsUserActor`

    The user this row's usage or cost is attributed to. Always a `user_actor`.

    - `BetaAnalyticsUserActor object`

      - `type: "user_actor"`

        Actor type. Always `"user_actor"`.

      - `deleted: boolean`

        True when the account has been deleted, or when the user is no longer a member of the organization or its associated organizations (for example, their membership was removed or they were deprovisioned via your identity provider). `email_address` and `name` follow the rules described on those fields. The `user_id` is still populated for reconciliation.

      - `email_address: string or null`

        The user's email address, including for most users who are no longer members of the organization or its associated organizations. Null when the account has been deleted and for system-minted service accounts, which have no person's mailbox behind them (check `name`). Can also be withheld (null) for a user who is no longer a member.

      - `name: string or null`

        The user's full name. Null when the user has not set a name. Returns `"Deleted User"` when the account itself has been deleted, or when the user is no longer a member of the organization or its associated organizations and the organization has chosen to hide the names of removed users. Otherwise, the name stays populated for removed users, unless `email_address` is withheld. The name is then null too. Rows for system-minted service accounts render the service name (for example, `"Claude Security"`) or null.

      - `user_id: string`

        Tagged user ID.

  - `amount: string`

    Amount (post-discount, pre-credit) in fractional cents (minor units).

  - `claude_tag_category: BetaAnalyticsClaudeTagCategory or null`

    Claude Tag (Claude in Slack) spend category: `engaged` (a person addressed Claude in a channel or thread), `proactive` (Claude responded without being addressed), `scheduled` (a scheduled routine ran), `monitoring` (Claude watching a channel it was asked to monitor), or `dm` (direct messages with Claude). Populated only when `claude_tag_category` is in `group_by[]`; null for usage that is not Claude Tag. New categories may be added over time.

    - `"dm"`

    - `"engaged"`

    - `"monitoring"`

    - `"proactive"`

    - `"scheduled"`

  - `claude_tag_user_id: string or null`

    Slack user ID (for example `U0123ABCDEF`) of the member the Claude Tag (Claude in Slack) usage is attributed to, not a claude.ai user ID. Populated only when `claude_tag_user_id` is in `group_by[]`; null for usage that is not Claude Tag and for Claude Tag usage that is not attributed to a single user (for example `monitoring`, and `proactive` usage Claude initiated), so per-user rows can sum to less than the Claude Tag total. Cannot be combined with `group_by[]=rbac_group_id` or the `rbac_group_ids[]` filter.

  - `context_window: BetaAnalyticsContextWindow or null`

    Context-window pricing tier of the usage or cost. Null unless `context_window` is in `group_by[]`; it can also be null on grouped rows with no context-window tier, such as code execution.

    - `"0-200k"`

    - `"200k-1M"`

  - `cost_type: BetaAnalyticsCostType or null`

    Cost component breakdown; null when returning the combined total.

    - `"code_execution"`

    - `"tokens"`

    - `"web_search"`

  - `currency: string`

    Currency code for the cost amount. Currently always `"USD"`.

    default: USD

  - `ending_at: string or null`

    End of the row's UTC time bucket (exclusive), as an RFC 3339 timestamp; equal to `starting_at` plus one `bucket_width`. Null unless `bucket_width` is set.

    format: date-time

  - `inference_geo: "global" or "us" or null`

    Inference region of the usage or cost. Null unless `inference_geo` is in `group_by[]`; it can also be null on grouped rows where the region is not set (the rows that `inference_geos[]=not_available` matches).

    - `"global"`

    - `"us"`

  - `list_amount: string`

    List-price amount (pre-discount) in fractional cents.

  - `model: string or null`

    Model that produced the usage or cost, as a model name in the form the `models[]` filter accepts (for example, `claude-opus-5-5`). Null unless `model` is in `group_by[]`; it can also be null on grouped rows whose usage or cost is not attributed to a specific model, such as code execution or some flat fees.

  - `product: string or null`

    Product surface that produced the usage or cost. Null unless product is in `group_by[]`; it can also be null on grouped rows whose usage cannot be attributed to a known surface. Values include `chat`, `claude_code`, `cowork`, `office_agent`, `claude_in_chrome`, `claude_design`, `claude-tag`, `chat_cowork_unified`, `claude_meetings`, and `science`. `claude-tag` is Claude Tag, the Claude product in Slack. `chat_cowork_unified` is Chat and Cowork unified, Cowork's features inside claude.ai chat: chat and Cowork usage by a member who has it turned on is reported under this value instead of `chat` or `cowork`. It is accepted as a filter only where Chat and Cowork unified is available. `claude_meetings` is work that Claude Meetings runs for the organization rather than for a user account. Some of that work is reported under `claude_code` instead, including work from before the organization's reports began to show `claude_meetings`. Other Claude Meetings usage, such as Claude using a member's connectors in a meeting, is reported as a member's own usage and not under `claude_meetings`. `science` is Claude Science. Use of the Claude Science plugin in chat and Cowork can be reported under `chat`, `cowork`, or `chat_cowork_unified` instead. `cc_security_autopatch` is work that Claude Security runs for the organization. Some unattributed usage is reported as "other".

  - `rbac_group_id: string or null`

    RBAC group (team) the usage is attributed to, in the public tagged `rbac_group_...` spelling — the same spelling the activity resources use for this key, so the same team has one id across resources and it round-trips as an `rbac_group_ids[]` filter value. Populated only when `rbac_group_id` is in `group_by[]`. Any-membership semantics: a user in several groups contributes their full usage to each of those groups' rows, so the named-group rows overlap and their sum can exceed the org total. A null value is the single unassigned row: users in no group on that (UTC) day. For the true org total, run the same query without `group_by[]`.

  - `requests: number or null`

    Number of API requests in this row's scope. Null when `group_by` includes `cost_type` or `token_type` (the count has no per-component attribution; read it from the ungrouped response). For sandbox / code-execution events, this counts execution spans rather than HTTP requests (these rows surface with `product: null`).

  - `slack_channel_id: string or null`

    Slack channel the usage originated from. Populated only when `slack_channel_id` is in `group_by[]`; null for usage outside Slack, for some Claude Tag usage that has no channel recorded, and for usage recorded before channel attribution was enabled.

  - `speed: "fast" or "standard" or null`

    Inference speed mode of the usage or cost: `fast` or `standard`. Null unless `speed` is in `group_by[]`.

    - `"fast"`

    - `"standard"`

  - `starting_at: string or null`

    Start of the row's UTC time bucket (inclusive), as an RFC 3339 timestamp. Null unless `bucket_width` is set; without `bucket_width`, each row aggregates the requested range with `starting_at` and `ending_at` each rounded down to the hour.

    format: date-time

  - `token_type: BetaAnalyticsTokenType or null`

    Token type when `cost_type` is `tokens`; null otherwise.

    - `"cache_creation.ephemeral_1h_input_tokens"`

    - `"cache_creation.ephemeral_5m_input_tokens"`

    - `"cache_read_input_tokens"`

    - `"output_tokens"`

    - `"uncached_input_tokens"`

- `data_refreshed_at: string or null`

  RFC 3339 timestamp of the export this response was served from. Null when no export yet covers any part of the requested range, in which case `data` is empty. Data beyond this watermark is incomplete; for stable results, set `ending_at` to this value or earlier. Data is typically refreshed every 4 hours. Values can be revised as late events arrive and reconciliation runs, until about 7 days after the end of the calendar month the usage falls in; for example, values for October 1 can change until about November 7.

  format: date-time

- `has_more: boolean`

  Whether another page is available. When true, pass `next_page` as the `page` parameter to fetch it.

- `next_page: string or null`

  Opaque cursor for the next page, or null when `has_more` is false. Pass it as the `page` parameter, keeping the other parameters unchanged. A cursor can expire after the underlying data refreshes; the request then returns HTTP 410 and pagination must restart from the first page.

- `organization_id: string`

  ID of the Organization.

#### Example

```bash
curl -G https://api.anthropic.com/v1/organizations/analytics/user_cost_report \
    -H 'anthropic-version: 2026-10-21' \
    -H "Authorization: Bearer $ANTHROPIC_API_KEY" \
    -d 'starting_at=2026-09-01T00:00:00Z'
```

##### Response (200)

```json
{
  "data": [
    {
      "actor": {
        "deleted": true,
        "email_address": "jane@example.com",
        "name": "Jane Smith",
        "type": "user_actor",
        "user_id": "user_01AbCdEfGhIjKlMnOpQrSt"
      },
      "amount": "41280.000000",
      "claude_tag_category": "dm",
      "claude_tag_user_id": "U0123ABCDEF",
      "context_window": "0-200k",
      "cost_type": "code_execution",
      "currency": "USD",
      "ending_at": "2019-12-27T18:11:19.117Z",
      "inference_geo": "global",
      "list_amount": "51600.000000",
      "model": "claude-opus-5-5",
      "product": "chat",
      "rbac_group_id": "rbac_group_012rppKaSVsmTo6NqRDXQXNF",
      "requests": 128,
      "slack_channel_id": "C0123ABCDEF",
      "speed": "fast",
      "starting_at": "2019-12-27T18:11:19.117Z",
      "token_type": "cache_creation.ephemeral_1h_input_tokens"
    }
  ],
  "data_refreshed_at": "2019-12-27T18:11:19.117Z",
  "has_more": true,
  "next_page": "next_page",
  "organization_id": "org_013FP9SaFPBg7Kw7fetjn6cF"
}
```