---
title: API Keys
url: https://platform.claude.com/docs/en/api/beta/organization/api_keys
---

# API Keys

## List API Keys

**GET** `/v1/organizations/api_keys`

List API Keys

### Query parameters

- `after_id: optional string`

  ID of the object to use as a cursor for pagination. When provided, returns the page of results immediately after this object.

- `before_id: optional string`

  ID of the object to use as a cursor for pagination. When provided, returns the page of results immediately before this object.

- `created_by_user_id: optional string`

  Filter by the ID of the User who created the object.

- `"key_types[]": optional array of BetaAPIKeyType`

  Filter by type of API key. Admin API keys are listed only if you ask for them.

  - `"legacy_admin"`

  - `"legacy_workspace"`

  - `"service_account"`

  - `"user"`

- `limit: optional number`

  Number of items to return per page.

  Defaults to `20`. Ranges from `1` to `1000`.

  default: 20, minimum: 1, maximum: 1000

- `"principal_ids[]": optional array of string`

  Filter by the ID of the user or service account that the API key acts as.
  An empty value matches the API keys that act as neither.

- `status: optional "active" or "archived" or "expired" or "inactive"`

  Filter by API key status.

  - `"active"`

  - `"archived"`

  - `"expired"`

  - `"inactive"`

- `workspace_id: optional string`

  Filter by Workspace ID.

### Headers

- `"anthropic-version": optional string`

  The version of the Claude API you want to use.

  Read more about versioning and our version history [here](https://platform.claude.com/docs/en/api/versioning?sdk=http).

### Returns

- `data: array of BetaAPIKey`

  - `type: "api_key"`

    Object type.

    For API Keys, this is always `"api_key"`.

    default: api_key

  - `id: string`

    ID of the API key.

  - `created_at: string`

    RFC 3339 datetime string indicating when the API Key was created.

    format: date-time

  - `created_by: BetaAPIKeyCreatedBy or null`

    The ID and type of the actor that created the API key, or `null` when the
    creator is not recorded (legacy, workload-identity-federated, or
    system-created keys).

    - `type: "service_account" or "user"`

      Type of the actor that created the object.

      - `"service_account"`

      - `"user"`

    - `id: string`

      ID of the actor that created the object.

  - `expires_at: string or null`

    RFC 3339 datetime string indicating when the API Key expires, or `null` if it never expires.

    format: date-time

  - `key_type: BetaAPIKeyType`

    Type of the API key.

    - `"user"` or `"service_account"`: acts as the user or service account in `principal`.
    - `"legacy_workspace"`: has a Workspace and no `principal`.
    - `"legacy_admin"`: an Admin API key, which has no Workspace and no `principal`.

    No type will ever need more data, because `principal` and `scope` hold it.

    - `"legacy_admin"`

    - `"legacy_workspace"`

    - `"service_account"`

    - `"user"`

  - `name: string`

    Name of the API key.

  - `partial_key_hint: string or null`

    Partially redacted hint for the API key.

  - `principal: BetaAPIKeyUserActor or BetaAPIKeyServiceAccountActor or null`

    The principal the API key acts as (a User or a Service Account), or `null` if the API key is not bound to a principal.

    - `BetaAPIKeyUserActor object`

      - `type: "user_actor"`

        Principal type. Always `"user_actor"` for a User.

        default: user_actor

      - `user_id: string`

        ID of the User the API key acts as.

    - `BetaAPIKeyServiceAccountActor object`

      - `type: "service_account_actor"`

        Principal type. Always `"service_account_actor"` for a Service Account.

        default: service_account_actor

      - `service_account_id: string`

        ID of the Service Account the API key acts as.

  - `scope: BetaAPIKeyOrganizationScope or BetaAPIKeyWorkspaceScope`

    Where the API key belongs: its Workspace (`{"type": "workspace", "workspace_id": "wrkspc_..."}`, with the Workspace's real ID even when it is the organization's default Workspace), or the organization (`{"type": "organization"}`) for an Admin API key or a principal-bound API key that has no Workspace.

    - `BetaAPIKeyOrganizationScope object`

      - `type: "organization"`

        Scope type. Always `"organization"`: the API key has no Workspace. Only a principal-bound API key or an Admin API key can have this scope.

        default: organization

    - `BetaAPIKeyWorkspaceScope object`

      - `type: "workspace"`

        Scope type. Always `"workspace"`: the API key belongs to one Workspace.

        default: workspace

      - `workspace_id: string`

        ID of the Workspace the API key belongs to, including when it is the organization's default Workspace.

  - `status: "active" or "archived" or "expired" or "inactive"`

    Status of the API key.

    - `"active"`

    - `"archived"`

    - `"expired"`

    - `"inactive"`

- `first_id: string or null`

  First ID in the `data` list. Can be used as the `before_id` for the previous page.

- `has_more: boolean`

  Indicates if there are more results in the requested page direction.

- `last_id: string or null`

  Last ID in the `data` list. Can be used as the `after_id` for the next page.

### Example

```bash
curl https://api.anthropic.com/v1/organizations/api_keys \
    -H 'anthropic-version: 2026-10-21' \
    -H "Authorization: Bearer $ANTHROPIC_API_KEY"
```

#### Response (200)

```json
{
  "data": [
    {
      "id": "apikey_01BcDeFgHjKmNpQrStUvWxYz",
      "created_at": "2024-10-30T23:58:27.427722Z",
      "created_by": {
        "id": "user_01WxYzAbCdEfGhJkMnPqRsTu",
        "type": "user"
      },
      "expires_at": "2024-10-30T23:58:27.427722Z",
      "key_type": "user",
      "name": "Developer Key",
      "partial_key_hint": "sk-ant-api03-R2D...igAA",
      "principal": {
        "type": "user_actor",
        "user_id": "user_01WxYzAbCdEfGhJkMnPqRsTu"
      },
      "scope": {
        "type": "workspace",
        "workspace_id": "wrkspc_01AbCdEfGhJkLmNpQrStUvWx"
      },
      "status": "active",
      "type": "api_key"
    }
  ],
  "first_id": "first_id",
  "has_more": true,
  "last_id": "last_id"
}
```

## Retrieve API Key (Admin API)

**GET** `/v1/organizations/api_keys/{api_key_id}`

Retrieve information about a single API key in your organization, looked up by its ID. This Admin API endpoint requires an Admin API key, is intended for programmatic key management, and never returns the key's secret value. To view or create your own API keys, go to [API keys](https://platform.claude.com/keys/api-keys) in the Claude Console.

### Path parameters

- `api_key_id: string`

  ID of the API key.

### Headers

- `"anthropic-version": optional string`

  The version of the Claude API you want to use.

  Read more about versioning and our version history [here](https://platform.claude.com/docs/en/api/versioning?sdk=http).

### Returns

- `BetaAPIKey object`

  - `type: "api_key"`

    Object type.

    For API Keys, this is always `"api_key"`.

    default: api_key

  - `id: string`

    ID of the API key.

  - `created_at: string`

    RFC 3339 datetime string indicating when the API Key was created.

    format: date-time

  - `created_by: BetaAPIKeyCreatedBy or null`

    The ID and type of the actor that created the API key, or `null` when the
    creator is not recorded (legacy, workload-identity-federated, or
    system-created keys).

    - `type: "service_account" or "user"`

      Type of the actor that created the object.

      - `"service_account"`

      - `"user"`

    - `id: string`

      ID of the actor that created the object.

  - `expires_at: string or null`

    RFC 3339 datetime string indicating when the API Key expires, or `null` if it never expires.

    format: date-time

  - `key_type: BetaAPIKeyType`

    Type of the API key.

    - `"user"` or `"service_account"`: acts as the user or service account in `principal`.
    - `"legacy_workspace"`: has a Workspace and no `principal`.
    - `"legacy_admin"`: an Admin API key, which has no Workspace and no `principal`.

    No type will ever need more data, because `principal` and `scope` hold it.

    - `"legacy_admin"`

    - `"legacy_workspace"`

    - `"service_account"`

    - `"user"`

  - `name: string`

    Name of the API key.

  - `partial_key_hint: string or null`

    Partially redacted hint for the API key.

  - `principal: BetaAPIKeyUserActor or BetaAPIKeyServiceAccountActor or null`

    The principal the API key acts as (a User or a Service Account), or `null` if the API key is not bound to a principal.

    - `BetaAPIKeyUserActor object`

      - `type: "user_actor"`

        Principal type. Always `"user_actor"` for a User.

        default: user_actor

      - `user_id: string`

        ID of the User the API key acts as.

    - `BetaAPIKeyServiceAccountActor object`

      - `type: "service_account_actor"`

        Principal type. Always `"service_account_actor"` for a Service Account.

        default: service_account_actor

      - `service_account_id: string`

        ID of the Service Account the API key acts as.

  - `scope: BetaAPIKeyOrganizationScope or BetaAPIKeyWorkspaceScope`

    Where the API key belongs: its Workspace (`{"type": "workspace", "workspace_id": "wrkspc_..."}`, with the Workspace's real ID even when it is the organization's default Workspace), or the organization (`{"type": "organization"}`) for an Admin API key or a principal-bound API key that has no Workspace.

    - `BetaAPIKeyOrganizationScope object`

      - `type: "organization"`

        Scope type. Always `"organization"`: the API key has no Workspace. Only a principal-bound API key or an Admin API key can have this scope.

        default: organization

    - `BetaAPIKeyWorkspaceScope object`

      - `type: "workspace"`

        Scope type. Always `"workspace"`: the API key belongs to one Workspace.

        default: workspace

      - `workspace_id: string`

        ID of the Workspace the API key belongs to, including when it is the organization's default Workspace.

  - `status: "active" or "archived" or "expired" or "inactive"`

    Status of the API key.

    - `"active"`

    - `"archived"`

    - `"expired"`

    - `"inactive"`

### Example

```bash
curl https://api.anthropic.com/v1/organizations/api_keys/$API_KEY_ID \
    -H 'anthropic-version: 2026-10-21' \
    -H "Authorization: Bearer $ANTHROPIC_API_KEY"
```

#### Response (200)

```json
{
  "id": "apikey_01BcDeFgHjKmNpQrStUvWxYz",
  "created_at": "2024-10-30T23:58:27.427722Z",
  "created_by": {
    "id": "user_01WxYzAbCdEfGhJkMnPqRsTu",
    "type": "user"
  },
  "expires_at": "2024-10-30T23:58:27.427722Z",
  "key_type": "user",
  "name": "Developer Key",
  "partial_key_hint": "sk-ant-api03-R2D...igAA",
  "principal": {
    "type": "user_actor",
    "user_id": "user_01WxYzAbCdEfGhJkMnPqRsTu"
  },
  "scope": {
    "type": "workspace",
    "workspace_id": "wrkspc_01AbCdEfGhJkLmNpQrStUvWx"
  },
  "status": "active",
  "type": "api_key"
}
```

## Update API Key

**POST** `/v1/organizations/api_keys/{api_key_id}`

Update API Key

### Path parameters

- `api_key_id: string`

  ID of the API key.

### Headers

- `"anthropic-version": optional string`

  The version of the Claude API you want to use.

  Read more about versioning and our version history [here](https://platform.claude.com/docs/en/api/versioning?sdk=http).

### Body parameters

- `name: optional string or null`

  Name of the API key.

  minLength: 1, maxLength: 500

- `status: optional "active" or "archived" or "inactive" or null`

  Status of the API key.

  - `"active"`

  - `"archived"`

  - `"inactive"`

### Returns

- `BetaAPIKey object`

  - `type: "api_key"`

    Object type.

    For API Keys, this is always `"api_key"`.

    default: api_key

  - `id: string`

    ID of the API key.

  - `created_at: string`

    RFC 3339 datetime string indicating when the API Key was created.

    format: date-time

  - `created_by: BetaAPIKeyCreatedBy or null`

    The ID and type of the actor that created the API key, or `null` when the
    creator is not recorded (legacy, workload-identity-federated, or
    system-created keys).

    - `type: "service_account" or "user"`

      Type of the actor that created the object.

      - `"service_account"`

      - `"user"`

    - `id: string`

      ID of the actor that created the object.

  - `expires_at: string or null`

    RFC 3339 datetime string indicating when the API Key expires, or `null` if it never expires.

    format: date-time

  - `key_type: BetaAPIKeyType`

    Type of the API key.

    - `"user"` or `"service_account"`: acts as the user or service account in `principal`.
    - `"legacy_workspace"`: has a Workspace and no `principal`.
    - `"legacy_admin"`: an Admin API key, which has no Workspace and no `principal`.

    No type will ever need more data, because `principal` and `scope` hold it.

    - `"legacy_admin"`

    - `"legacy_workspace"`

    - `"service_account"`

    - `"user"`

  - `name: string`

    Name of the API key.

  - `partial_key_hint: string or null`

    Partially redacted hint for the API key.

  - `principal: BetaAPIKeyUserActor or BetaAPIKeyServiceAccountActor or null`

    The principal the API key acts as (a User or a Service Account), or `null` if the API key is not bound to a principal.

    - `BetaAPIKeyUserActor object`

      - `type: "user_actor"`

        Principal type. Always `"user_actor"` for a User.

        default: user_actor

      - `user_id: string`

        ID of the User the API key acts as.

    - `BetaAPIKeyServiceAccountActor object`

      - `type: "service_account_actor"`

        Principal type. Always `"service_account_actor"` for a Service Account.

        default: service_account_actor

      - `service_account_id: string`

        ID of the Service Account the API key acts as.

  - `scope: BetaAPIKeyOrganizationScope or BetaAPIKeyWorkspaceScope`

    Where the API key belongs: its Workspace (`{"type": "workspace", "workspace_id": "wrkspc_..."}`, with the Workspace's real ID even when it is the organization's default Workspace), or the organization (`{"type": "organization"}`) for an Admin API key or a principal-bound API key that has no Workspace.

    - `BetaAPIKeyOrganizationScope object`

      - `type: "organization"`

        Scope type. Always `"organization"`: the API key has no Workspace. Only a principal-bound API key or an Admin API key can have this scope.

        default: organization

    - `BetaAPIKeyWorkspaceScope object`

      - `type: "workspace"`

        Scope type. Always `"workspace"`: the API key belongs to one Workspace.

        default: workspace

      - `workspace_id: string`

        ID of the Workspace the API key belongs to, including when it is the organization's default Workspace.

  - `status: "active" or "archived" or "expired" or "inactive"`

    Status of the API key.

    - `"active"`

    - `"archived"`

    - `"expired"`

    - `"inactive"`

### Errors

Any method can also return the general [HTTP errors](https://platform.claude.com/docs/en/api/errors?sdk=http).

Each code below is the value of `error.details.error_code` in the response body.

- `org_api_key_limit_exceeded` (HTTP status 400)

  The organization has reached its limit of active API keys.

- `workspace_api_key_limit_exceeded` (HTTP status 400)

  The workspace has reached its limit of active API keys.

- `api_key_requester_unconfirmed` (HTTP status 403)

  The API could not confirm that this request came from your organization, so it refused a change to an API key. If you were updating an API key, the key did not change. If you were archiving a service account, it is archived, but some of its API keys are not. If you were removing a user, they are still a member, but they may be signed out and some of their API keys may be turned off. It is safe to send the same request again. If the error continues, contact Anthropic support and give them the `request_id` from this response.

- `sandbox_egress_restricted` (HTTP status 403)

  The request came from a Claude sandbox with restricted network access, which is not allowed to make this request. Send it from outside the sandbox, or from a sandbox with unrestricted network access.

### Example

```bash
curl https://api.anthropic.com/v1/organizations/api_keys/$API_KEY_ID \
    -H 'Content-Type: application/json' \
    -H 'anthropic-version: 2026-10-21' \
    -H "Authorization: Bearer $ANTHROPIC_API_KEY" \
    -d '{}'
```

#### Response (200)

```json
{
  "id": "apikey_01BcDeFgHjKmNpQrStUvWxYz",
  "created_at": "2024-10-30T23:58:27.427722Z",
  "created_by": {
    "id": "user_01WxYzAbCdEfGhJkMnPqRsTu",
    "type": "user"
  },
  "expires_at": "2024-10-30T23:58:27.427722Z",
  "key_type": "user",
  "name": "Developer Key",
  "partial_key_hint": "sk-ant-api03-R2D...igAA",
  "principal": {
    "type": "user_actor",
    "user_id": "user_01WxYzAbCdEfGhJkMnPqRsTu"
  },
  "scope": {
    "type": "workspace",
    "workspace_id": "wrkspc_01AbCdEfGhJkLmNpQrStUvWx"
  },
  "status": "active",
  "type": "api_key"
}
```

## Enable API Key

**POST** `/v1/organizations/api_keys/{api_key_id}/enable`

Turn a disabled API key back on.

Its `status` becomes `active`. An archived or expired API key can't be turned back
on, and a disabled Admin API key can be turned back on only in the Console.

### Path parameters

- `api_key_id: string`

  ID of the API key.

### Headers

- `"anthropic-version": optional string`

  The version of the Claude API you want to use.

  Read more about versioning and our version history [here](https://platform.claude.com/docs/en/api/versioning?sdk=http).

### Returns

- `BetaAPIKey object`

  - `type: "api_key"`

    Object type.

    For API Keys, this is always `"api_key"`.

    default: api_key

  - `id: string`

    ID of the API key.

  - `created_at: string`

    RFC 3339 datetime string indicating when the API Key was created.

    format: date-time

  - `created_by: BetaAPIKeyCreatedBy or null`

    The ID and type of the actor that created the API key, or `null` when the
    creator is not recorded (legacy, workload-identity-federated, or
    system-created keys).

    - `type: "service_account" or "user"`

      Type of the actor that created the object.

      - `"service_account"`

      - `"user"`

    - `id: string`

      ID of the actor that created the object.

  - `expires_at: string or null`

    RFC 3339 datetime string indicating when the API Key expires, or `null` if it never expires.

    format: date-time

  - `key_type: BetaAPIKeyType`

    Type of the API key.

    - `"user"` or `"service_account"`: acts as the user or service account in `principal`.
    - `"legacy_workspace"`: has a Workspace and no `principal`.
    - `"legacy_admin"`: an Admin API key, which has no Workspace and no `principal`.

    No type will ever need more data, because `principal` and `scope` hold it.

    - `"legacy_admin"`

    - `"legacy_workspace"`

    - `"service_account"`

    - `"user"`

  - `name: string`

    Name of the API key.

  - `partial_key_hint: string or null`

    Partially redacted hint for the API key.

  - `principal: BetaAPIKeyUserActor or BetaAPIKeyServiceAccountActor or null`

    The principal the API key acts as (a User or a Service Account), or `null` if the API key is not bound to a principal.

    - `BetaAPIKeyUserActor object`

      - `type: "user_actor"`

        Principal type. Always `"user_actor"` for a User.

        default: user_actor

      - `user_id: string`

        ID of the User the API key acts as.

    - `BetaAPIKeyServiceAccountActor object`

      - `type: "service_account_actor"`

        Principal type. Always `"service_account_actor"` for a Service Account.

        default: service_account_actor

      - `service_account_id: string`

        ID of the Service Account the API key acts as.

  - `scope: BetaAPIKeyOrganizationScope or BetaAPIKeyWorkspaceScope`

    Where the API key belongs: its Workspace (`{"type": "workspace", "workspace_id": "wrkspc_..."}`, with the Workspace's real ID even when it is the organization's default Workspace), or the organization (`{"type": "organization"}`) for an Admin API key or a principal-bound API key that has no Workspace.

    - `BetaAPIKeyOrganizationScope object`

      - `type: "organization"`

        Scope type. Always `"organization"`: the API key has no Workspace. Only a principal-bound API key or an Admin API key can have this scope.

        default: organization

    - `BetaAPIKeyWorkspaceScope object`

      - `type: "workspace"`

        Scope type. Always `"workspace"`: the API key belongs to one Workspace.

        default: workspace

      - `workspace_id: string`

        ID of the Workspace the API key belongs to, including when it is the organization's default Workspace.

  - `status: "active" or "archived" or "expired" or "inactive"`

    Status of the API key.

    - `"active"`

    - `"archived"`

    - `"expired"`

    - `"inactive"`

### Errors

Any method can also return the general [HTTP errors](https://platform.claude.com/docs/en/api/errors?sdk=http).

Each code below is the value of `error.details.error_code` in the response body.

- `org_api_key_limit_exceeded` (HTTP status 400)

  The organization has reached its limit of active API keys.

- `workspace_api_key_limit_exceeded` (HTTP status 400)

  The workspace has reached its limit of active API keys.

- `api_key_requester_unconfirmed` (HTTP status 403)

  The API could not confirm that this request came from your organization, so it refused a change to an API key. If you were updating an API key, the key did not change. If you were archiving a service account, it is archived, but some of its API keys are not. If you were removing a user, they are still a member, but they may be signed out and some of their API keys may be turned off. It is safe to send the same request again. If the error continues, contact Anthropic support and give them the `request_id` from this response.

- `sandbox_egress_restricted` (HTTP status 403)

  The request came from a Claude sandbox with restricted network access, which is not allowed to make this request. Send it from outside the sandbox, or from a sandbox with unrestricted network access.

### Example

```bash
curl https://api.anthropic.com/v1/organizations/api_keys/$API_KEY_ID/enable \
    -X POST \
    -H 'Content-Length: 0' \
    -H 'anthropic-version: 2026-10-21' \
    -H "Authorization: Bearer $ANTHROPIC_API_KEY"
```

#### Response (200)

```json
{
  "id": "apikey_01BcDeFgHjKmNpQrStUvWxYz",
  "created_at": "2024-10-30T23:58:27.427722Z",
  "created_by": {
    "id": "user_01WxYzAbCdEfGhJkMnPqRsTu",
    "type": "user"
  },
  "expires_at": "2024-10-30T23:58:27.427722Z",
  "key_type": "user",
  "name": "Developer Key",
  "partial_key_hint": "sk-ant-api03-R2D...igAA",
  "principal": {
    "type": "user_actor",
    "user_id": "user_01WxYzAbCdEfGhJkMnPqRsTu"
  },
  "scope": {
    "type": "workspace",
    "workspace_id": "wrkspc_01AbCdEfGhJkLmNpQrStUvWx"
  },
  "status": "active",
  "type": "api_key"
}
```

## Disable API Key

**POST** `/v1/organizations/api_keys/{api_key_id}/disable`

Turn an API key off until it's enabled again.

Its `status` becomes `inactive`, and requests that use it are refused.

### Path parameters

- `api_key_id: string`

  ID of the API key.

### Headers

- `"anthropic-version": optional string`

  The version of the Claude API you want to use.

  Read more about versioning and our version history [here](https://platform.claude.com/docs/en/api/versioning?sdk=http).

### Returns

- `BetaAPIKey object`

  - `type: "api_key"`

    Object type.

    For API Keys, this is always `"api_key"`.

    default: api_key

  - `id: string`

    ID of the API key.

  - `created_at: string`

    RFC 3339 datetime string indicating when the API Key was created.

    format: date-time

  - `created_by: BetaAPIKeyCreatedBy or null`

    The ID and type of the actor that created the API key, or `null` when the
    creator is not recorded (legacy, workload-identity-federated, or
    system-created keys).

    - `type: "service_account" or "user"`

      Type of the actor that created the object.

      - `"service_account"`

      - `"user"`

    - `id: string`

      ID of the actor that created the object.

  - `expires_at: string or null`

    RFC 3339 datetime string indicating when the API Key expires, or `null` if it never expires.

    format: date-time

  - `key_type: BetaAPIKeyType`

    Type of the API key.

    - `"user"` or `"service_account"`: acts as the user or service account in `principal`.
    - `"legacy_workspace"`: has a Workspace and no `principal`.
    - `"legacy_admin"`: an Admin API key, which has no Workspace and no `principal`.

    No type will ever need more data, because `principal` and `scope` hold it.

    - `"legacy_admin"`

    - `"legacy_workspace"`

    - `"service_account"`

    - `"user"`

  - `name: string`

    Name of the API key.

  - `partial_key_hint: string or null`

    Partially redacted hint for the API key.

  - `principal: BetaAPIKeyUserActor or BetaAPIKeyServiceAccountActor or null`

    The principal the API key acts as (a User or a Service Account), or `null` if the API key is not bound to a principal.

    - `BetaAPIKeyUserActor object`

      - `type: "user_actor"`

        Principal type. Always `"user_actor"` for a User.

        default: user_actor

      - `user_id: string`

        ID of the User the API key acts as.

    - `BetaAPIKeyServiceAccountActor object`

      - `type: "service_account_actor"`

        Principal type. Always `"service_account_actor"` for a Service Account.

        default: service_account_actor

      - `service_account_id: string`

        ID of the Service Account the API key acts as.

  - `scope: BetaAPIKeyOrganizationScope or BetaAPIKeyWorkspaceScope`

    Where the API key belongs: its Workspace (`{"type": "workspace", "workspace_id": "wrkspc_..."}`, with the Workspace's real ID even when it is the organization's default Workspace), or the organization (`{"type": "organization"}`) for an Admin API key or a principal-bound API key that has no Workspace.

    - `BetaAPIKeyOrganizationScope object`

      - `type: "organization"`

        Scope type. Always `"organization"`: the API key has no Workspace. Only a principal-bound API key or an Admin API key can have this scope.

        default: organization

    - `BetaAPIKeyWorkspaceScope object`

      - `type: "workspace"`

        Scope type. Always `"workspace"`: the API key belongs to one Workspace.

        default: workspace

      - `workspace_id: string`

        ID of the Workspace the API key belongs to, including when it is the organization's default Workspace.

  - `status: "active" or "archived" or "expired" or "inactive"`

    Status of the API key.

    - `"active"`

    - `"archived"`

    - `"expired"`

    - `"inactive"`

### Errors

Any method can also return the general [HTTP errors](https://platform.claude.com/docs/en/api/errors?sdk=http).

Each code below is the value of `error.details.error_code` in the response body.

- `api_key_requester_unconfirmed` (HTTP status 403)

  The API could not confirm that this request came from your organization, so it refused a change to an API key. If you were updating an API key, the key did not change. If you were archiving a service account, it is archived, but some of its API keys are not. If you were removing a user, they are still a member, but they may be signed out and some of their API keys may be turned off. It is safe to send the same request again. If the error continues, contact Anthropic support and give them the `request_id` from this response.

- `sandbox_egress_restricted` (HTTP status 403)

  The request came from a Claude sandbox with restricted network access, which is not allowed to make this request. Send it from outside the sandbox, or from a sandbox with unrestricted network access.

### Example

```bash
curl https://api.anthropic.com/v1/organizations/api_keys/$API_KEY_ID/disable \
    -X POST \
    -H 'Content-Length: 0' \
    -H 'anthropic-version: 2026-10-21' \
    -H "Authorization: Bearer $ANTHROPIC_API_KEY"
```

#### Response (200)

```json
{
  "id": "apikey_01BcDeFgHjKmNpQrStUvWxYz",
  "created_at": "2024-10-30T23:58:27.427722Z",
  "created_by": {
    "id": "user_01WxYzAbCdEfGhJkMnPqRsTu",
    "type": "user"
  },
  "expires_at": "2024-10-30T23:58:27.427722Z",
  "key_type": "user",
  "name": "Developer Key",
  "partial_key_hint": "sk-ant-api03-R2D...igAA",
  "principal": {
    "type": "user_actor",
    "user_id": "user_01WxYzAbCdEfGhJkMnPqRsTu"
  },
  "scope": {
    "type": "workspace",
    "workspace_id": "wrkspc_01AbCdEfGhJkLmNpQrStUvWx"
  },
  "status": "active",
  "type": "api_key"
}
```

## Revoke API Key

**POST** `/v1/organizations/api_keys/{api_key_id}/revoke`

Turn an API key off for good. This can't be undone.

Its `status` becomes `archived`, and requests that use it are refused. If this
returns a 5xx error, the API key might still work, so send the request again.

### Path parameters

- `api_key_id: string`

  ID of the API key.

### Headers

- `"anthropic-version": optional string`

  The version of the Claude API you want to use.

  Read more about versioning and our version history [here](https://platform.claude.com/docs/en/api/versioning?sdk=http).

### Returns

- `BetaAPIKey object`

  - `type: "api_key"`

    Object type.

    For API Keys, this is always `"api_key"`.

    default: api_key

  - `id: string`

    ID of the API key.

  - `created_at: string`

    RFC 3339 datetime string indicating when the API Key was created.

    format: date-time

  - `created_by: BetaAPIKeyCreatedBy or null`

    The ID and type of the actor that created the API key, or `null` when the
    creator is not recorded (legacy, workload-identity-federated, or
    system-created keys).

    - `type: "service_account" or "user"`

      Type of the actor that created the object.

      - `"service_account"`

      - `"user"`

    - `id: string`

      ID of the actor that created the object.

  - `expires_at: string or null`

    RFC 3339 datetime string indicating when the API Key expires, or `null` if it never expires.

    format: date-time

  - `key_type: BetaAPIKeyType`

    Type of the API key.

    - `"user"` or `"service_account"`: acts as the user or service account in `principal`.
    - `"legacy_workspace"`: has a Workspace and no `principal`.
    - `"legacy_admin"`: an Admin API key, which has no Workspace and no `principal`.

    No type will ever need more data, because `principal` and `scope` hold it.

    - `"legacy_admin"`

    - `"legacy_workspace"`

    - `"service_account"`

    - `"user"`

  - `name: string`

    Name of the API key.

  - `partial_key_hint: string or null`

    Partially redacted hint for the API key.

  - `principal: BetaAPIKeyUserActor or BetaAPIKeyServiceAccountActor or null`

    The principal the API key acts as (a User or a Service Account), or `null` if the API key is not bound to a principal.

    - `BetaAPIKeyUserActor object`

      - `type: "user_actor"`

        Principal type. Always `"user_actor"` for a User.

        default: user_actor

      - `user_id: string`

        ID of the User the API key acts as.

    - `BetaAPIKeyServiceAccountActor object`

      - `type: "service_account_actor"`

        Principal type. Always `"service_account_actor"` for a Service Account.

        default: service_account_actor

      - `service_account_id: string`

        ID of the Service Account the API key acts as.

  - `scope: BetaAPIKeyOrganizationScope or BetaAPIKeyWorkspaceScope`

    Where the API key belongs: its Workspace (`{"type": "workspace", "workspace_id": "wrkspc_..."}`, with the Workspace's real ID even when it is the organization's default Workspace), or the organization (`{"type": "organization"}`) for an Admin API key or a principal-bound API key that has no Workspace.

    - `BetaAPIKeyOrganizationScope object`

      - `type: "organization"`

        Scope type. Always `"organization"`: the API key has no Workspace. Only a principal-bound API key or an Admin API key can have this scope.

        default: organization

    - `BetaAPIKeyWorkspaceScope object`

      - `type: "workspace"`

        Scope type. Always `"workspace"`: the API key belongs to one Workspace.

        default: workspace

      - `workspace_id: string`

        ID of the Workspace the API key belongs to, including when it is the organization's default Workspace.

  - `status: "active" or "archived" or "expired" or "inactive"`

    Status of the API key.

    - `"active"`

    - `"archived"`

    - `"expired"`

    - `"inactive"`

### Errors

Any method can also return the general [HTTP errors](https://platform.claude.com/docs/en/api/errors?sdk=http).

Each code below is the value of `error.details.error_code` in the response body.

- `api_key_requester_unconfirmed` (HTTP status 403)

  The API could not confirm that this request came from your organization, so it refused a change to an API key. If you were updating an API key, the key did not change. If you were archiving a service account, it is archived, but some of its API keys are not. If you were removing a user, they are still a member, but they may be signed out and some of their API keys may be turned off. It is safe to send the same request again. If the error continues, contact Anthropic support and give them the `request_id` from this response.

- `sandbox_egress_restricted` (HTTP status 403)

  The request came from a Claude sandbox with restricted network access, which is not allowed to make this request. Send it from outside the sandbox, or from a sandbox with unrestricted network access.

### Example

```bash
curl https://api.anthropic.com/v1/organizations/api_keys/$API_KEY_ID/revoke \
    -X POST \
    -H 'Content-Length: 0' \
    -H 'anthropic-version: 2026-10-21' \
    -H "Authorization: Bearer $ANTHROPIC_API_KEY"
```

#### Response (200)

```json
{
  "id": "apikey_01BcDeFgHjKmNpQrStUvWxYz",
  "created_at": "2024-10-30T23:58:27.427722Z",
  "created_by": {
    "id": "user_01WxYzAbCdEfGhJkMnPqRsTu",
    "type": "user"
  },
  "expires_at": "2024-10-30T23:58:27.427722Z",
  "key_type": "user",
  "name": "Developer Key",
  "partial_key_hint": "sk-ant-api03-R2D...igAA",
  "principal": {
    "type": "user_actor",
    "user_id": "user_01WxYzAbCdEfGhJkMnPqRsTu"
  },
  "scope": {
    "type": "workspace",
    "workspace_id": "wrkspc_01AbCdEfGhJkLmNpQrStUvWx"
  },
  "status": "active",
  "type": "api_key"
}
```

## Domain types

### Beta API Key

- `BetaAPIKey object`

  - `type: "api_key"`

    Object type.

    For API Keys, this is always `"api_key"`.

    default: api_key

  - `id: string`

    ID of the API key.

  - `created_at: string`

    RFC 3339 datetime string indicating when the API Key was created.

    format: date-time

  - `created_by: BetaAPIKeyCreatedBy or null`

    The ID and type of the actor that created the API key, or `null` when the
    creator is not recorded (legacy, workload-identity-federated, or
    system-created keys).

    - `type: "service_account" or "user"`

      Type of the actor that created the object.

      - `"service_account"`

      - `"user"`

    - `id: string`

      ID of the actor that created the object.

  - `expires_at: string or null`

    RFC 3339 datetime string indicating when the API Key expires, or `null` if it never expires.

    format: date-time

  - `key_type: BetaAPIKeyType`

    Type of the API key.

    - `"user"` or `"service_account"`: acts as the user or service account in `principal`.
    - `"legacy_workspace"`: has a Workspace and no `principal`.
    - `"legacy_admin"`: an Admin API key, which has no Workspace and no `principal`.

    No type will ever need more data, because `principal` and `scope` hold it.

    - `"legacy_admin"`

    - `"legacy_workspace"`

    - `"service_account"`

    - `"user"`

  - `name: string`

    Name of the API key.

  - `partial_key_hint: string or null`

    Partially redacted hint for the API key.

  - `principal: BetaAPIKeyUserActor or BetaAPIKeyServiceAccountActor or null`

    The principal the API key acts as (a User or a Service Account), or `null` if the API key is not bound to a principal.

    - `BetaAPIKeyUserActor object`

      - `type: "user_actor"`

        Principal type. Always `"user_actor"` for a User.

        default: user_actor

      - `user_id: string`

        ID of the User the API key acts as.

    - `BetaAPIKeyServiceAccountActor object`

      - `type: "service_account_actor"`

        Principal type. Always `"service_account_actor"` for a Service Account.

        default: service_account_actor

      - `service_account_id: string`

        ID of the Service Account the API key acts as.

  - `scope: BetaAPIKeyOrganizationScope or BetaAPIKeyWorkspaceScope`

    Where the API key belongs: its Workspace (`{"type": "workspace", "workspace_id": "wrkspc_..."}`, with the Workspace's real ID even when it is the organization's default Workspace), or the organization (`{"type": "organization"}`) for an Admin API key or a principal-bound API key that has no Workspace.

    - `BetaAPIKeyOrganizationScope object`

      - `type: "organization"`

        Scope type. Always `"organization"`: the API key has no Workspace. Only a principal-bound API key or an Admin API key can have this scope.

        default: organization

    - `BetaAPIKeyWorkspaceScope object`

      - `type: "workspace"`

        Scope type. Always `"workspace"`: the API key belongs to one Workspace.

        default: workspace

      - `workspace_id: string`

        ID of the Workspace the API key belongs to, including when it is the organization's default Workspace.

  - `status: "active" or "archived" or "expired" or "inactive"`

    Status of the API key.

    - `"active"`

    - `"archived"`

    - `"expired"`

    - `"inactive"`

### Beta API Key Created By

- `BetaAPIKeyCreatedBy object`

  - `type: "service_account" or "user"`

    Type of the actor that created the object.

    - `"service_account"`

    - `"user"`

  - `id: string`

    ID of the actor that created the object.

### Beta API Key Organization Scope

- `BetaAPIKeyOrganizationScope object`

  - `type: "organization"`

    Scope type. Always `"organization"`: the API key has no Workspace. Only a principal-bound API key or an Admin API key can have this scope.

    default: organization

### Beta API Key Service Account Actor

- `BetaAPIKeyServiceAccountActor object`

  - `type: "service_account_actor"`

    Principal type. Always `"service_account_actor"` for a Service Account.

    default: service_account_actor

  - `service_account_id: string`

    ID of the Service Account the API key acts as.

### Beta API Key Type

- `BetaAPIKeyType = "legacy_admin" or "legacy_workspace" or "service_account" or "user"`

  Type of an API key.

  - `"legacy_admin"`

  - `"legacy_workspace"`

  - `"service_account"`

  - `"user"`

### Beta API Key User Actor

- `BetaAPIKeyUserActor object`

  - `type: "user_actor"`

    Principal type. Always `"user_actor"` for a User.

    default: user_actor

  - `user_id: string`

    ID of the User the API key acts as.

### Beta API Key Workspace Scope

- `BetaAPIKeyWorkspaceScope object`

  - `type: "workspace"`

    Scope type. Always `"workspace"`: the API key belongs to one Workspace.

    default: workspace

  - `workspace_id: string`

    ID of the Workspace the API key belongs to, including when it is the organization's default Workspace.