---
title: Approve Connector Request
url: https://platform.claude.com/docs/en/api/beta/organization/connector_requests/approve
---

# Approve Connector Request

**POST** `/v1/organizations/connector_requests/{directory_connector_id}/approve`

Approve the organization's Connector Request for one directory connector: enable the
connector for the organization and approve every member waiting on it.

The connector is enabled exactly as when an owner enables it in claude.ai with no
options: under the listing's name and URL, without managed sign-in, and with no RBAC
Role assignment, so members whose role grants all connectors can use it at once. Every
waiting member is approved, with this key as `resolved_by` and one new `resolution_id`,
any Connector Request Block on the connector is removed, and the returned Connector
Request's `connector_id` is the enabled Connector's ID. If the organization already has
a Connector for the listing, nothing is created and the members are approved against it.

The call is accepted while the Connector Request is `pending` or `approved`. While it is
`approved` and the organization still has the Connector, the call enables nothing and
only removes any block. While it is `denied`, the call returns a `400` with error code
`connector_request_denied`, because enabling a connector with nobody waiting would
leave the status `denied`. Enable the connector in claude.ai's settings instead, or
remove any Connector Request Block and approve after a member asks again.

Some connectors cannot be enabled through this API while the organization has no
Connector for the listing, and return a `400`: one that needs input at enable time that
only claude.ai's settings can take (`connector_requires_setup`, whose `details.setup`
says which input), one the organization enabled earlier and has since removed
(`connector_previously_removed`), any connector while the organization must accept
legal terms each time it enables one (`legal_attestation_required`), and one that
cannot be enabled in claude.ai either (`connector_unavailable`). In the first three
cases an owner can enable the connector in claude.ai, which approves this request; in
the last, deny the request so that the members waiting on it are answered. Approvals
that enable a connector are also rate limited for each organization, beyond the Admin
API's request limits, and a `429` means nothing changed.

Approving is done in steps that each take effect on their own. A `503` means the call
may have stopped part of the way: a Connector it enabled stays enabled, members it
approved stay approved, and repeating the call finishes it. A `503` with error code
`block_not_removed` means that everything but removing the block was done. Repeat the
call, or delete the Connector Request Block, to finish.

**Accepted credentials:** an Admin API key with the `write:connector_requests` scope.

Every request must include the beta header `anthropic-beta: ce-connectors-2026-09-16`. A request without it returns `404`, exactly as if the endpoint did not exist. The Connectors API is in beta and is available to Claude Enterprise organizations only. It is not available to Claude Platform (Claude Console) organizations, or to organizations with HIPAA readiness enabled.

## Path parameters

- `directory_connector_id: string`

  ID of the connector's listing in the connector directory (prefixed `mcpd_`), the same ID as `directory_connector.id` on Connector Requests and Connector Request Blocks.

## Headers

- `"anthropic-beta": array of AnthropicBeta`

  This endpoint is in beta: requests must send `ce-connectors-2026-09-16` in this header.

  - `string`

  - `"computer-use-2024-10-22"`

  - `"computer-use-2025-01-24"`

  - `"output-128k-2025-02-19"`

  - `"mcp-client-2025-04-04"`

  - `"mcp-client-2025-11-20"`

  - `"dev-full-thinking-2025-05-14"`

  - `"interleaved-thinking-2025-05-14"`

  - `"code-execution-2025-05-22"`

  - `"context-1m-2025-08-07"`

  - `"context-management-2025-06-27"`

  - `"model-context-window-exceeded-2025-08-26"`

  - `"fast-mode-2026-02-01"`

  - `"output-300k-2026-03-24"`

  - `"user-profiles-2026-03-24"`

  - `"user-profiles-2026-08-18"`

  - `"user-profiles-2026-09-04"`

  - `"advisor-tool-2026-03-01"`

  - `"managed-agents-2026-04-01"`

  - `"dreaming-2026-04-21"`

  - `"thinking-token-count-2026-05-13"`

  - `"server-side-fallback-2026-06-01"`

  - `"server-side-fallback-2026-07-01"`

  - `"fallback-credit-2026-06-01"`

  - `"fallback-credit-2026-07-01"`

  - `"agent-memory-2026-07-22"`

  - `"mid-conversation-tool-changes-2026-07-01"`

  - `"compact-2026-01-12"`

  - `"computer-use-2025-11-24"`

  - `"mcp-tunnels-2026-06-22"`

  - `"structured-outputs-2025-11-13"`

  - `"task-budgets-2026-03-13"`

  - `"thinking-display-updates-2026-08-18"`

  - `"mid-conversation-output-config-2026-07-01"`

  - `"thinking-binding-controls-2026-08-01"`

  - `"mid-conversation-system-clear-at-2026-08-21"`

  - `"compact-2026-09-04"`

  - `"inline-tools-2026-09-15"`

  - `"mcp-client-2026-09-15"`

  - `"ce-plugins-2026-09-01"`

  - `"spend-limit-reads-2026-09-26"`

  - `"telemetry-destinations-2026-08-11"`

  - `"webhooks-2026-10-07"`

  - `"admin-user-sign-out-2026-10-08"`

  - `"message-threads-2026-08-12"`

  - `"analytics-usage-cost-2026-08-24"`

  - `"experimental-claude-tag-2026-10-21"`

  - `"admin-ip-allowlist-2026-10-22"`

  - `"ce-claude-code-managed-settings-2026-10-06"`

  - `"ce-connectors-2026-09-16"`

  - `"ce-project-tags-2026-10-09"`

  - `"efs-2026-10-01"`

  - `"google-managed-data-controls-2026-09-01"`

  - `"mcp-client-2026-11-21"`

  - `"platform-efs-attestation-2026-11-05"`

  - `"resumption-2026-10-08"`

  - `"thinking-display-titles-2026-12-01"`

  - `"user-profiles-billing-2026-10-01"`

## Returns

- `BetaConnectorRequest object`

  The requests the organization's current members made for one directory connector,
  gathered into one object. It has no ID of its own and is addressed by
  `directory_connector.id`.

  - `type: "connector_request"`

    Object type. Always `connector_request`.

    default: connector_request

  - `blocked: boolean`

    Whether a Connector Request Block is set on the connector, so that members cannot ask for it.

  - `connector_id: string or null`

    ID of the organization's Connector for this listing (prefixed `mcpsrv_`), however it was added. null while the organization has none, including after it removed one.

  - `created_at: string`

    RFC 3339 datetime string: when the earliest of its current requesters asked.

    format: date-time

  - `directory_connector: BetaDirectoryConnector`

    The directory connector the members asked for.

    - `type: "directory_connector"`

      Object type. Always `directory_connector`.

      default: directory_connector

    - `id: string`

      Tagged ID of the directory listing (`mcpd_` prefix). The same for every organization; distinct from the `mcpsrv_` ID an organization's enabled connector has.

    - `description: string or null`

      The listing's one-line description; null when the listing gives none, or once delisted.

    - `directory_url: string or null`

      The listing's page in the connector directory on claude.ai; null when the listing has no page yet, or once delisted.

    - `name: string or null`

      The listing's display name as members see it; when the directory no longer lists the connector, the name it last gave it, or null.

    - `url: string or null`

      The origin (scheme://host[:port]) of the server's URL, never its path or query; null when the listing has no fixed URL (none, or one chosen at enable time), or once delisted.

  - `latest_requested_at: string`

    RFC 3339 datetime string: when a member most recently asked.

    format: date-time

  - `resolution_id: string or null`

    Identifies the decision that `status` reports (prefixed `rsln_`); the same on every requester that decision answered. null while `pending`, or when that decision was made before decisions had identifiers.

  - `resolved_at: string or null`

    RFC 3339 datetime string: when the decision that `status` reports was made; null while `pending`.

    format: date-time

  - `resolved_by: BetaConnectorRequestResolvedBy or null`

    Who made the decision that `status` reports: an `api_actor` for an Admin API key, named even after the key is deleted, or a `user_actor` for an owner in claude.ai. null while `pending`, when the deciding owner has left the organization or deleted their account, or when Anthropic enabled the connector.

    - `BetaConnectorUserActor object`

      A member of the organization, by identity only: their user ID, name and
      email address.

      - `type: "user_actor"`

        Actor type. Always `user_actor`.

        default: user_actor

      - `email_address: string or null`

        The member's email address; null if the account was deleted.

      - `name: string or null`

        The member's full name; null if not set or the account was deleted.

      - `user_id: string`

        Tagged ID of the user (`user_` prefix).

    - `BetaConnectorAPIActor object`

      The Admin API key that acted, identified by its ID.

      - `type: "api_actor"`

        Actor type. Always `api_actor`.

        default: api_actor

      - `api_key_id: string`

        Tagged ID of the API key (`apikey_` prefix).

  - `status: BetaConnectorRequestStatus`

    `pending` while any member is waiting for a decision; otherwise the most recent decision, `approved` or `denied`, whether made through this API or in claude.ai. It reports the requests, not whether the connector is enabled now.

    - `"approved"`

    - `"denied"`

    - `"pending"`

## Errors

Any method can also return the general [HTTP errors](https://platform.claude.com/docs/en/api/errors?sdk=http).

Each code below is the value of `error.details.error_code` in the response body.

- `cmek_key_disabled` (HTTP status 400)

  The workspace's customer-managed encryption key is disabled or revoked. Re-enable the key, then retry.

- `connector_previously_removed` (HTTP status 400)

  The organization enabled this connector earlier and has since removed it, and only an owner in claude.ai can enable it again, which approves the Connector Request.

- `connector_request_denied` (HTTP status 400)

  The Connector Request was denied and no member is waiting on it, so it cannot be approved. Enable the connector in claude.ai's settings, or remove any Connector Request Block and approve after a member asks again.

- `connector_requires_setup` (HTTP status 400)

  Enabling the connector needs input that only claude.ai's settings can take, so it cannot be enabled through this API. An owner who enables it in claude.ai approves the Connector Request.

- `connector_unavailable` (HTTP status 400)

  The connector cannot be enabled for the organization, through this API or in claude.ai: for example, the connector directory no longer lists it or does not offer it to the organization. Deny the Connector Request so that the members waiting on it are answered.

- `legal_attestation_required` (HTTP status 400)

  The organization must accept legal terms each time it enables a connector, which only a signed-in owner can do, so the connector cannot be enabled through this API. An owner who enables it in claude.ai approves the Connector Request.

- `too_many_connector_requests` (HTTP status 400)

  There are more connector requests than this endpoint can read in one call, and retrying will not help. The message says which filter, if any, narrows the call.

- `sandbox_egress_restricted` (HTTP status 403)

  The request came from a Claude sandbox with restricted network access, which is not allowed to make this request. Send it from outside the sandbox, or from a sandbox with unrestricted network access.

- `block_not_removed` (HTTP status 503)

  The connector was enabled and the Connector Request approved, but its Connector Request Block could not be removed. Repeat the request, or delete the block, to finish.

## Example

```bash
curl https://api.anthropic.com/v1/organizations/connector_requests/$DIRECTORY_CONNECTOR_ID/approve \
    -X POST \
    -H 'Content-Length: 0' \
    -H 'anthropic-version: 2026-10-21' \
    -H 'anthropic-beta: ce-connectors-2026-09-16' \
    -H "Authorization: Bearer $ANTHROPIC_API_KEY"
```

### Response (200)

```json
{
  "blocked": true,
  "connector_id": "connector_id",
  "created_at": "2019-12-27T18:11:19.117Z",
  "directory_connector": {
    "id": "id",
    "description": "description",
    "directory_url": "directory_url",
    "name": "name",
    "type": "directory_connector",
    "url": "url"
  },
  "latest_requested_at": "2019-12-27T18:11:19.117Z",
  "resolution_id": "resolution_id",
  "resolved_at": "2019-12-27T18:11:19.117Z",
  "resolved_by": {
    "email_address": "email_address",
    "name": "name",
    "type": "user_actor",
    "user_id": "user_id"
  },
  "status": "approved",
  "type": "connector_request"
}
```