---
title: Approve Spend Limit Increase Request
url: https://platform.claude.com/docs/en/api/beta/organization/spend_limits/increase_requests/approve
---

# Approve Spend Limit Increase Request

**POST** `/v1/organizations/spend_limit_increase_requests/{spend_limit_increase_request_id}/approve`

Approve a pending spend limit increase request.

Writes a per-user spend limit at `amount` for the requester and
transitions the request to `approved`. `period` defaults to the period
the member was blocked on. Anthropic emails the requester unless
`suppress_notification` is set.

## Path parameters

- `spend_limit_increase_request_id: string`

  ID of the spend limit increase request.

## Headers

- `"anthropic-version": optional string`

  The version of the Claude API you want to use.

  Read more about versioning and our version history [here](https://platform.claude.com/docs/en/api/versioning?sdk=http).

## Body parameters

- `amount: string`

  New per-user spend limit as a non-negative integer decimal string (minor units).

- `period: optional BetaSpendLimitPeriod or null`

  - `"daily"`

  - `"monthly"`

  - `"weekly"`

- `suppress_notification: optional boolean`

## Returns

- `type: "spend_limit_increase_request"`

  default: spend_limit_increase_request

- `id: string`

- `actor: BetaSpendLimitIncreaseRequestActor`

  Who submitted the increase request.

  - `BetaSpendLimitUserActor object`

    A user within the organization. `name` and `email_address` are
    null when the underlying account is unavailable or has been deleted;
    `deleted` is true only for deleted accounts.

    - `type: "user_actor"`

      Actor type. Always `user_actor`.

      default: user_actor

    - `deleted: boolean`

      True only when the underlying account has been deleted.

      default: false

    - `email_address: string or null`

      The user's email address. Null when the account is unavailable or has been deleted.

    - `name: string or null`

      The user's current display name. Null when the account is unavailable, has been deleted, or has no name set.

    - `user_id: string`

      Tagged ID of the user.

  - `BetaSpendLimitScopedAPIKeyActor object`

    A scoped Admin API key acting on behalf of the organization.

    - `type: "scoped_api_key_actor"`

      default: scoped_api_key_actor

    - `scoped_api_key_id: string`

- `created_at: string`

  format: date-time

- `period: BetaSpendLimitPeriod`

  - `"daily"`

  - `"monthly"`

  - `"weekly"`

- `resolution: BetaSpendLimitIncreaseRequestResolution or null`

  How the request was resolved, or `null` while it is pending.

  - `BetaSpendLimitIncreaseRequestDecisionResolution object`

    The request was resolved in some way other than automatic approval: an
    approve or deny call to this API, an admin's action in claude.ai, or an
    action by Anthropic.

    - `type: "decision"`

      Always `decision` for this variant.

      default: decision

  - `BetaSpendLimitIncreaseRequestAutoApprovalResolution object`

    The request was approved automatically under the organization's
    auto-approval setting. The member's per-user limit for the request's
    `period` was raised by a fixed amount for the rest of that period. While
    the raise is in place, that limit's `auto_raise` field says when it
    expires.

    - `type: "auto_approval"`

      Always `auto_approval` for this variant.

      default: auto_approval

    - `amount: string`

      The per-user limit the approval set, as a non-negative integer decimal string in the minor unit of `currency`.

    - `currency: string`

      ISO 4217 code of the currency of `amount` and `increase_amount`.

    - `increase_amount: string`

      What the approval added to the limit that stopped the member, as a non-negative integer decimal string in the minor unit of `currency`.

- `resolved_at: string or null`

  format: date-time

- `resolved_by: BetaSpendLimitIncreaseRequestResolvedBy or null`

  Who approved or denied the increase request.

  - `BetaSpendLimitUserActor object`

    A user within the organization. `name` and `email_address` are
    null when the underlying account is unavailable or has been deleted;
    `deleted` is true only for deleted accounts.

  - `BetaSpendLimitScopedAPIKeyActor object`

    A scoped Admin API key acting on behalf of the organization.

- `spend_limit: BetaSpendLimit or null`

  A configured spend limit: a cap on metered spend for one scope and period.

  - `type: "spend_limit"`

    Object type. Always `spend_limit`.

    default: spend_limit

  - `id: string`

    Unique tagged ID of the spend limit (`spl_...`).

  - `amount: string or null`

    Limit amount as a non-negative integer decimal string in the minor unit of `currency` (cents for USD): "50000" is $500.00. `null` means no numeric cap is configured at this scope — see the effective report for whether a limit applies.

  - `auto_raise: BetaSpendLimitAutoRaise or null`

    Read-only. The automatic raise on this limit, or `null` if it has none. Only a Claude Enterprise member's per-user limit can have one. The raise is set when the member's spend-limit increase request is approved automatically, and Anthropic reverts the limit some time after the raise's `expires_at`. Setting the limit to a different amount before the revert, through this API or in claude.ai, ends the raise for good: this field becomes `null` and the limit is not reverted, even if a later write sets the raised amount again. Setting the same amount leaves the raise in place, and the limit still reverts. A later period's automatic approval can start a new raise on the same limit.

    - `expires_at: string`

      RFC 3339 datetime at which the raise expires: the start of the limit's next period. The limit keeps the raised amount until Anthropic reverts it some time later, so this can be in the past.

      format: date-time

    - `reverts_to: BetaSpendLimitAutoRaiseRevertsTo`

      What the revert does: restore the member's earlier per-user amount, or remove this limit so an inherited one applies again.

      - `BetaSpendLimitAutoRaiseRevertsToAmount object`

        The member had a per-user limit before the raise. The revert restores
        this amount.

        - `type: "amount"`

          Always `amount` for this variant.

          default: amount

        - `amount: string`

          The per-user limit the member had before the raise, as a non-negative integer decimal string in the minor unit of the limit's `currency`.

      - `BetaSpendLimitAutoRaiseRevertsToInherited object`

        The member had no per-user limit for this period before the raise. The
        revert removes this limit, and any inherited limit applies again.

        - `type: "inherited"`

          Always `inherited` for this variant.

          default: inherited

    - `spend_limit_increase_request_id: string`

      Tagged ID (`slir_...`) of the spend-limit increase request whose automatic approval set this limit.

  - `created_at: string`

    RFC 3339 datetime at which the spend limit was created.

    format: date-time

  - `currency: string`

    ISO 4217 code of the organization's billing currency; the unit for `amount`.

  - `is_enabled: boolean`

    Read-only. `false` when extra usage is switched off for this organization (`organization` limit); `amount` is kept and applies again when it's switched back on. Always `true` for other limits.

  - `period: BetaSpendLimitPeriod`

    Length of the window the limit resets over. `amount` caps spend within each period.

  - `scope: BetaSpendLimitUserScope or BetaSpendLimitSeatTierScope or BetaSpendLimitRBACGroupScope or 4 more`

    What the limit applies to. A tagged union on `type`; each variant carries the identifier for its scope.

    - `BetaSpendLimitUserScope object`

      Scope selecting a single member of the organization.

      - `type: "user"`

        Scope type. Always `user` for this scope.

        default: user

      - `user_id: string`

        Tagged ID of the member the spend limit applies to.

    - `BetaSpendLimitSeatTierScope object`

      - `type: "seat_tier"`

        default: seat_tier

      - `seat_tier: string`

    - `BetaSpendLimitRBACGroupScope object`

      - `type: "rbac_group"`

        default: rbac_group

      - `rbac_group_id: string`

    - `BetaSpendLimitOrganizationServiceScope object`

      - `type: "organization_service"`

        default: organization_service

      - `service: string`

    - `BetaSpendLimitOrganizationScope object`

      - `type: "organization"`

        default: organization

    - `BetaSpendLimitWorkspaceScope object`

      Scope selecting one workspace of a Claude Console organization.

      - `type: "workspace"`

        Scope type. Always `workspace` for this scope.

        default: workspace

      - `workspace_id: string`

        Tagged ID of the workspace the spend limit applies to.

    - `BetaSpendLimitUsageTierScope object`

      Scope of the monthly spend cap Anthropic sets for a Claude Console
      organization from its usage tier, or a higher cap Anthropic granted the
      organization. Read-only; its `created_at` and `updated_at` are the
      organization's creation time, so `amount` can change while `updated_at` stays
      the same.

      - `type: "usage_tier"`

        Scope type. Always `usage_tier` for this scope.

        default: usage_tier

  - `updated_at: string`

    RFC 3339 datetime at which the spend limit was last modified.

    format: date-time

- `spend_summary: BetaSpendSummary or null`

  Per-member effective-limit report row (`GET /spend_limits/effective`).

  - `actor: BetaSpendLimitUserActor or BetaSpendLimitScopedAPIKeyActor`

    - `BetaSpendLimitUserActor object`

      A user within the organization. `name` and `email_address` are
      null when the underlying account is unavailable or has been deleted;
      `deleted` is true only for deleted accounts.

    - `BetaSpendLimitScopedAPIKeyActor object`

      A scoped Admin API key acting on behalf of the organization.

  - `amount: string or null`

    Effective limit amount as a non-negative integer decimal string in the minor unit of `currency` (cents for USD). `null` means no limit applies for this row's `period` — each period resolves independently, so another period may still cap this member.

  - `auto_raise: BetaSpendLimitAutoRaise or null`

    The `auto_raise` of the limit that `spend_limit_id` identifies: `null` unless `source` is the member's own per-user limit (type `user`) and that limit has an automatic raise.

  - `currency: string`

    ISO 4217 code of the organization's billing currency; the unit for `amount` and `period_to_date_spend`.

  - `period: BetaSpendLimitPeriod`

    Period this row's effective limit and spend are reported for.

  - `period_to_date_spend: string`

    The member's spend so far in the current period, as a non-negative decimal string in the minor unit of `currency` (cents for USD). May carry fractional minor units up to three decimal places (e.g. `"12050.5"`) — metered usage is not rounded to whole cents. Reads as `"0"` when the spend reading is temporarily unavailable.

  - `scope: BetaSpendLimitUserScope or BetaSpendLimitSeatTierScope or BetaSpendLimitRBACGroupScope or 4 more`

    - `BetaSpendLimitUserScope object`

      Scope selecting a single member of the organization.

    - `BetaSpendLimitSeatTierScope object`

    - `BetaSpendLimitRBACGroupScope object`

    - `BetaSpendLimitOrganizationServiceScope object`

    - `BetaSpendLimitOrganizationScope object`

    - `BetaSpendLimitWorkspaceScope object`

      Scope selecting one workspace of a Claude Console organization.

    - `BetaSpendLimitUsageTierScope object`

      Scope of the monthly spend cap Anthropic sets for a Claude Console
      organization from its usage tier, or a higher cap Anthropic granted the
      organization. Read-only; its `created_at` and `updated_at` are the
      organization's creation time, so `amount` can change while `updated_at` stays
      the same.

  - `source: BetaSpendLimitUserScope or BetaSpendLimitSeatTierScope or BetaSpendLimitRBACGroupScope or 4 more`

    - `BetaSpendLimitUserScope object`

      Scope selecting a single member of the organization.

    - `BetaSpendLimitSeatTierScope object`

    - `BetaSpendLimitRBACGroupScope object`

    - `BetaSpendLimitOrganizationServiceScope object`

    - `BetaSpendLimitOrganizationScope object`

    - `BetaSpendLimitWorkspaceScope object`

      Scope selecting one workspace of a Claude Console organization.

    - `BetaSpendLimitUsageTierScope object`

      Scope of the monthly spend cap Anthropic sets for a Claude Console
      organization from its usage tier, or a higher cap Anthropic granted the
      organization. Read-only; its `created_at` and `updated_at` are the
      organization's creation time, so `amount` can change while `updated_at` stays
      the same.

  - `spend_limit_id: string`

- `status: BetaSpendLimitIncreaseRequestStatus`

  - `"approved"`

  - `"denied"`

  - `"pending"`

## Errors

Any method can also return the general [HTTP errors](https://platform.claude.com/docs/en/api/errors?sdk=http).

Each code below is the value of `error.details.error_code` in the response body.

- `sandbox_egress_restricted` (HTTP status 403)

  The request came from a Claude sandbox with restricted network access, which is not allowed to make this request. Send it from outside the sandbox, or from a sandbox with unrestricted network access.

## Example

```bash
curl https://api.anthropic.com/v1/organizations/spend_limit_increase_requests/$SPEND_LIMIT_INCREASE_REQUEST_ID/approve \
    -H 'Content-Type: application/json' \
    -H 'anthropic-version: 2026-10-21' \
    -H "Authorization: Bearer $ANTHROPIC_API_KEY" \
    -d '{
          "amount": "50000",
          "period": "monthly"
        }'
```

### Response (200)

```json
{
  "id": "id",
  "actor": {
    "deleted": true,
    "email_address": "email_address",
    "name": "name",
    "type": "user_actor",
    "user_id": "user_01WxYzAbCdEfGhJkMnPqRsTu"
  },
  "created_at": "2019-12-27T18:11:19.117Z",
  "period": "daily",
  "resolution": {
    "type": "decision"
  },
  "resolved_at": "2019-12-27T18:11:19.117Z",
  "resolved_by": {
    "deleted": true,
    "email_address": "email_address",
    "name": "name",
    "type": "user_actor",
    "user_id": "user_01WxYzAbCdEfGhJkMnPqRsTu"
  },
  "spend_limit": {
    "id": "id",
    "amount": "50000",
    "auto_raise": {
      "expires_at": "2019-12-27T18:11:19.117Z",
      "reverts_to": {
        "amount": "50000",
        "type": "amount"
      },
      "spend_limit_increase_request_id": "spend_limit_increase_request_id"
    },
    "created_at": "2019-12-27T18:11:19.117Z",
    "currency": "USD",
    "is_enabled": true,
    "period": "daily",
    "scope": {
      "type": "user",
      "user_id": "user_01WxYzAbCdEfGhJkMnPqRsTu"
    },
    "type": "spend_limit",
    "updated_at": "2019-12-27T18:11:19.117Z"
  },
  "spend_summary": {
    "actor": {
      "deleted": true,
      "email_address": "email_address",
      "name": "name",
      "type": "user_actor",
      "user_id": "user_01WxYzAbCdEfGhJkMnPqRsTu"
    },
    "amount": "50000",
    "auto_raise": {
      "expires_at": "2019-12-27T18:11:19.117Z",
      "reverts_to": {
        "amount": "50000",
        "type": "amount"
      },
      "spend_limit_increase_request_id": "spend_limit_increase_request_id"
    },
    "currency": "USD",
    "period": "daily",
    "period_to_date_spend": "12050.5",
    "scope": {
      "type": "user",
      "user_id": "user_01WxYzAbCdEfGhJkMnPqRsTu"
    },
    "source": {
      "type": "user",
      "user_id": "user_01WxYzAbCdEfGhJkMnPqRsTu"
    },
    "spend_limit_id": "spend_limit_id"
  },
  "status": "approved",
  "type": "spend_limit_increase_request"
}
```