---
title: Apps
url: https://platform.claude.com/docs/en/api/beta/organization/analytics/apps
---

# Apps

## Apps › Chat › Projects

### Get Chat Project Usage

**GET** `/v1/organizations/analytics/apps/chat/projects`

Get per-project activity for a given day, with cursor-based pagination.

Returns activity metrics for each project in the organization, sorted by
project ID. Use `group_by[]` to break projects out per member or per RBAC
group, and `filter[]` to scope results; the parameter descriptions list the
supported dimensions. Available to organizations on a Claude Enterprise
plan. Requires an API key with the `read:analytics` scope.

#### Query parameters

- `date: optional string`

  UTC date in YYYY-MM-DD format. The day to get project activity for. Data is typically available with a 1-day lag (varies by query; the error for a too-recent date names the latest available day) and may be revised by a few percent over the following days. No earlier than 2026-01-01.

  format: date

- `ending_date: optional string`

  UTC date in YYYY-MM-DD format. End of the date range (exclusive); only valid with `starting_date`. Data is typically available with a 1-day lag (varies by query; the error for a too-recent date names the latest available day), so this can be at most today — which is also the default when omitted, resolved once when the first page is served and reused for the rest of the pagination sequence. At most 366 days after `starting_date`.

  format: date

- `"filter[]": optional array of string`

  Filters as `dimension:value`, e.g. `filter[]=rbac_group_id:{id}`. Repeat the param for OR within a dimension and across dimensions for AND. Supported dimensions on this endpoint: `project_id`, `rbac_group_id`, `user_id`. Value forms: `project_id` takes a tagged project id (`claude_proj_...`); `rbac_group_id` takes the tagged id (`rbac_group_...`, as emitted in responses and by the spend-limits API) or a bare group UUID, and matches users who held the group at any point during each covered UTC day (time-of-usage attribution); `user_id` takes a tagged user id (`user_...`), as emitted in responses. An unsupported dimension returns 400. At most 100 entries.

  maxItems: 100

- `"group_by[]": optional array of BetaAnalyticsProjectGroupBy`

  Dimensions to break results out by (e.g. `group_by[]=user_id`). Supported on this endpoint: `rbac_group_id`, `user_id`. Grouped rows carry the requested dimension values as additional fields and paginate like ungrouped responses via `next_page`; an unsupported dimension returns 400. `rbac_group_id` attributes a user to every group they held at any point during each covered UTC day, so grouped rows are not an exclusive partition and can sum above org-level totals. At most 100 entries.

  maxItems: 100

  - `"rbac_group_id"`

  - `"user_id"`

- `limit: optional number`

  Number of results per page (1-1000, default 100).

  minimum: 1, maximum: 1000

- `order: optional BetaAnalyticsOrder`

  Sort direction: `asc` or `desc`. Defaults to `asc` for the endpoint's sort column and to `desc` when `order_by` names a metric (a top-N ranking). Applies to `order_by`, or to the endpoint's default sort field when `order_by` is omitted.

  - `"asc"`

  - `"desc"`

- `order_by: optional string`

  Sort field. Supported on this endpoint: `project_id`. An unsupported value returns 400. The default is `project_id`. Sending it, or `order` without `order_by`, returns 400 if the request also has `group_by[]` or a filter on `rbac_group_id` or `user_id`.

- `page: optional string`

  Opaque cursor from a previous response's `next_page` field.

- `starting_date: optional string`

  UTC date in YYYY-MM-DD format. Start of a date range (inclusive). Enables rollup mode: one row per entity aggregated over the whole range — addable counters are summed across days, and a distinct count is never summed where summing could double-count (a field's range value is recomputed exactly over the window, approximate with typical error under 2%, null, or — for the creation-event counts, whose per-day values cannot overlap — a per-day sum that is itself exact; each field's own description says which). Use either `date` or `starting_date`, not both. Data is typically available with a 1-day lag (varies by query; the error for a too-recent date names the latest available day) and may be revised by a few percent over the following days. No earlier than 2026-01-01.

  format: date

#### Headers

- `"anthropic-version": optional string`

  The version of the Claude API you want to use.

  Read more about versioning and our version history [here](https://platform.claude.com/docs/en/api/versioning?sdk=http).

#### Returns

- `data: array of BetaAnalyticsProjectActivity`

  - `created_at: string or null`

    Project creation timestamp in RFC 3339 format. Null if the project was deleted before attribution was recorded.

    format: date-time

  - `created_by: BetaAnalyticsUser or null`

    User who created the project. Null if the project was deleted before attribution was recorded, or if the creator's account no longer exists.

    - `type: "user"`

      Object type. Always `user`.

      default: user

    - `id: string`

      Tagged user identifier (e.g. `user_...`)

    - `email_address: string`

      Email address of the user

  - `distinct_conversation_count: number or null`

    Number of distinct conversations in the project. Null on aggregated rows where a distinct count cannot be computed.

  - `distinct_user_count: number`

    Number of distinct users who used the project on the requested day, or, in date-range mode, over the requested window — recomputed as an exact distinct count over the window, never a sum of per-day values.

  - `message_count: number`

    Number of messages sent in the project on the requested day

  - `project_id: string`

    Tagged project identifier (e.g. `claude_proj_...`)

  - `project_name: string`

    Name of the project

  - `rbac_group_id: optional string or null`

    Tagged RBAC group identifier (`rbac_group_...`), matching the spend-limits API spelling. Present only when the request grouped by `rbac_group_id`.

  - `rbac_group_name: optional string or null`

    Resolved RBAC group display name, alongside `rbac_group_id` when name resolution is available. Null if the group has been deleted or its name could not be resolved; `rbac_group_id` remains the stable key.

  - `user_id: optional string or null`

    Tagged user identifier (e.g. `user_...`). Present only when the request grouped by `user_id`.

- `next_page: string or null`

  Opaque cursor for the next page, or null if no more results

#### Example

```bash
curl https://api.anthropic.com/v1/organizations/analytics/apps/chat/projects \
    -H 'anthropic-version: 2026-10-21' \
    -H "Authorization: Bearer $ANTHROPIC_API_KEY"
```

##### Response (200)

```json
{
  "data": [
    {
      "created_at": "2019-12-27T18:11:19.117Z",
      "created_by": {
        "id": "id",
        "email_address": "email_address",
        "type": "user"
      },
      "distinct_conversation_count": 0,
      "distinct_user_count": 0,
      "message_count": 0,
      "project_id": "project_id",
      "project_name": "project_name",
      "rbac_group_id": "rbac_group_id",
      "rbac_group_name": "rbac_group_name",
      "user_id": "user_id"
    }
  ],
  "next_page": "next_page"
}
```