---
title: Apps
url: https://platform.claude.com/docs/en/api/beta/organization/apps
---

# Apps

## Apps › Project Tag Keys

### List Project Tag Keys

**GET** `/v1/organizations/apps/project_tag_keys`

List the organization's tag keys, newest first.

**Accepted credentials:** an organization-level Admin API key with the `read:project_tags` scope.

Every request must include the beta header `anthropic-beta: ce-project-tags-2026-10-09`. The SDKs and the `ant` CLI send it for you. A request without it, or from an organization that doesn't have access to project tags, returns `404`. The Admin API for project tags is in beta for eligible Claude Enterprise organizations. See [Before you begin](https://platform.claude.com/docs/en/manage-claude/project-tags?sdk=http#before-you-begin).

#### Query parameters

- `include_archived: optional boolean`

  Whether to include archived tag keys. Defaults to `false`.

  default: false

- `limit: optional number`

  Number of items to return per page.

  Defaults to `20`. Ranges from `1` to `1000`.

  default: 20, minimum: 1, maximum: 1000

- `page: optional string`

  Cursor from the previous response's `next_page`. Send it with the same `include_archived` as that request. Otherwise, the request returns `400`.

  maxLength: 1024

#### Headers

- `"anthropic-version": optional string`

  The version of the Claude API you want to use.

  Read more about versioning and our version history [here](https://platform.claude.com/docs/en/api/versioning?sdk=http).

- `"anthropic-beta": array of AnthropicBeta`

  This endpoint is in beta: requests must send `ce-project-tags-2026-10-09` in this header.

  - `string`

  - `"computer-use-2024-10-22"`

  - `"computer-use-2025-01-24"`

  - `"output-128k-2025-02-19"`

  - `"mcp-client-2025-04-04"`

  - `"mcp-client-2025-11-20"`

  - `"dev-full-thinking-2025-05-14"`

  - `"interleaved-thinking-2025-05-14"`

  - `"code-execution-2025-05-22"`

  - `"context-1m-2025-08-07"`

  - `"context-management-2025-06-27"`

  - `"model-context-window-exceeded-2025-08-26"`

  - `"fast-mode-2026-02-01"`

  - `"output-300k-2026-03-24"`

  - `"user-profiles-2026-03-24"`

  - `"user-profiles-2026-08-18"`

  - `"user-profiles-2026-09-04"`

  - `"advisor-tool-2026-03-01"`

  - `"managed-agents-2026-04-01"`

  - `"dreaming-2026-04-21"`

  - `"thinking-token-count-2026-05-13"`

  - `"server-side-fallback-2026-06-01"`

  - `"server-side-fallback-2026-07-01"`

  - `"fallback-credit-2026-06-01"`

  - `"fallback-credit-2026-07-01"`

  - `"agent-memory-2026-07-22"`

  - `"mid-conversation-tool-changes-2026-07-01"`

  - `"compact-2026-01-12"`

  - `"computer-use-2025-11-24"`

  - `"mcp-tunnels-2026-06-22"`

  - `"structured-outputs-2025-11-13"`

  - `"task-budgets-2026-03-13"`

  - `"thinking-display-updates-2026-08-18"`

  - `"mid-conversation-output-config-2026-07-01"`

  - `"thinking-binding-controls-2026-08-01"`

  - `"mid-conversation-system-clear-at-2026-08-21"`

  - `"compact-2026-09-04"`

  - `"inline-tools-2026-09-15"`

  - `"mcp-client-2026-09-15"`

  - `"ce-plugins-2026-09-01"`

  - `"spend-limit-reads-2026-09-26"`

  - `"telemetry-destinations-2026-08-11"`

  - `"webhooks-2026-10-07"`

  - `"admin-user-sign-out-2026-10-08"`

  - `"message-threads-2026-08-12"`

  - `"analytics-usage-cost-2026-08-24"`

  - `"experimental-claude-tag-2026-10-21"`

  - `"admin-ip-allowlist-2026-10-22"`

  - `"ce-claude-code-managed-settings-2026-10-06"`

  - `"ce-connectors-2026-09-16"`

  - `"ce-project-tags-2026-10-09"`

  - `"efs-2026-10-01"`

  - `"google-managed-data-controls-2026-09-01"`

  - `"mcp-client-2026-11-21"`

  - `"platform-efs-attestation-2026-11-05"`

  - `"resumption-2026-10-08"`

  - `"thinking-display-titles-2026-12-01"`

  - `"user-profiles-billing-2026-10-01"`

#### Returns

- `data: array of BetaProjectTagKey`

  Tag keys on this page, newest first.

  - `type: "project_tag_key"`

    Object type. Always `project_tag_key`.

    default: project_tag_key

  - `id: string`

    ID of the tag key (prefixed `tkey_`).

  - `allow_any_value: boolean`

    Whether a project can be given a value that is not on the key's list. If `true`, it can be given any valid value except the key's archived listed values. If `false`, it can be given only the key's active listed values.

  - `allow_on_chats_and_sessions: boolean`

    Whether the tag key is also allowed on chats and sessions. Always `false` while the key is archived.

  - `archived_at: string or null`

    RFC 3339 datetime at which the tag key was archived, or `null` while it is active.

    format: date-time

  - `created_at: string`

    RFC 3339 datetime at which the tag key was created.

    format: date-time

  - `key: string`

    The key's name, as it appears in a project's `tags`.

- `next_page: string or null`

  Opaque cursor for the next page, or `null` if there are no more results. Pass it as `page`.

#### Errors

Any method can also return the general [HTTP errors](https://platform.claude.com/docs/en/api/errors?sdk=http).

Each code below is the value of `error.details.error_code` in the response body.

- `cmek_key_disabled` (HTTP status 400)

  The workspace's customer-managed encryption key is disabled or revoked. Re-enable the key, then retry.

- `sandbox_egress_restricted` (HTTP status 403)

  The request came from a Claude sandbox with restricted network access, which is not allowed to make this request. Send it from outside the sandbox, or from a sandbox with unrestricted network access.

#### Example

```bash
curl https://api.anthropic.com/v1/organizations/apps/project_tag_keys \
    -H 'anthropic-version: 2026-10-21' \
    -H 'anthropic-beta: ce-project-tags-2026-10-09' \
    -H "Authorization: Bearer $ANTHROPIC_API_KEY"
```

##### Response (200)

```json
{
  "data": [
    {
      "id": "id",
      "allow_any_value": true,
      "allow_on_chats_and_sessions": true,
      "archived_at": "2019-12-27T18:11:19.117Z",
      "created_at": "2019-12-27T18:11:19.117Z",
      "key": "key",
      "type": "project_tag_key"
    }
  ],
  "next_page": "next_page"
}
```

### Get Project Tag Key

**GET** `/v1/organizations/apps/project_tag_keys/{project_tag_key_id}`

Retrieve a tag key, archived or not.

**Accepted credentials:** an organization-level Admin API key with the `read:project_tags` scope.

Every request must include the beta header `anthropic-beta: ce-project-tags-2026-10-09`. The SDKs and the `ant` CLI send it for you. A request without it, or from an organization that doesn't have access to project tags, returns `404`. The Admin API for project tags is in beta for eligible Claude Enterprise organizations. See [Before you begin](https://platform.claude.com/docs/en/manage-claude/project-tags?sdk=http#before-you-begin).

#### Path parameters

- `project_tag_key_id: string`

  ID of the tag key (prefixed `tkey_`).

#### Headers

- `"anthropic-version": optional string`

  The version of the Claude API you want to use.

  Read more about versioning and our version history [here](https://platform.claude.com/docs/en/api/versioning?sdk=http).

- `"anthropic-beta": array of AnthropicBeta`

  This endpoint is in beta: requests must send `ce-project-tags-2026-10-09` in this header.

  - `string`

  - `"computer-use-2024-10-22"`

  - `"computer-use-2025-01-24"`

  - `"output-128k-2025-02-19"`

  - `"mcp-client-2025-04-04"`

  - `"mcp-client-2025-11-20"`

  - `"dev-full-thinking-2025-05-14"`

  - `"interleaved-thinking-2025-05-14"`

  - `"code-execution-2025-05-22"`

  - `"context-1m-2025-08-07"`

  - `"context-management-2025-06-27"`

  - `"model-context-window-exceeded-2025-08-26"`

  - `"fast-mode-2026-02-01"`

  - `"output-300k-2026-03-24"`

  - `"user-profiles-2026-03-24"`

  - `"user-profiles-2026-08-18"`

  - `"user-profiles-2026-09-04"`

  - `"advisor-tool-2026-03-01"`

  - `"managed-agents-2026-04-01"`

  - `"dreaming-2026-04-21"`

  - `"thinking-token-count-2026-05-13"`

  - `"server-side-fallback-2026-06-01"`

  - `"server-side-fallback-2026-07-01"`

  - `"fallback-credit-2026-06-01"`

  - `"fallback-credit-2026-07-01"`

  - `"agent-memory-2026-07-22"`

  - `"mid-conversation-tool-changes-2026-07-01"`

  - `"compact-2026-01-12"`

  - `"computer-use-2025-11-24"`

  - `"mcp-tunnels-2026-06-22"`

  - `"structured-outputs-2025-11-13"`

  - `"task-budgets-2026-03-13"`

  - `"thinking-display-updates-2026-08-18"`

  - `"mid-conversation-output-config-2026-07-01"`

  - `"thinking-binding-controls-2026-08-01"`

  - `"mid-conversation-system-clear-at-2026-08-21"`

  - `"compact-2026-09-04"`

  - `"inline-tools-2026-09-15"`

  - `"mcp-client-2026-09-15"`

  - `"ce-plugins-2026-09-01"`

  - `"spend-limit-reads-2026-09-26"`

  - `"telemetry-destinations-2026-08-11"`

  - `"webhooks-2026-10-07"`

  - `"admin-user-sign-out-2026-10-08"`

  - `"message-threads-2026-08-12"`

  - `"analytics-usage-cost-2026-08-24"`

  - `"experimental-claude-tag-2026-10-21"`

  - `"admin-ip-allowlist-2026-10-22"`

  - `"ce-claude-code-managed-settings-2026-10-06"`

  - `"ce-connectors-2026-09-16"`

  - `"ce-project-tags-2026-10-09"`

  - `"efs-2026-10-01"`

  - `"google-managed-data-controls-2026-09-01"`

  - `"mcp-client-2026-11-21"`

  - `"platform-efs-attestation-2026-11-05"`

  - `"resumption-2026-10-08"`

  - `"thinking-display-titles-2026-12-01"`

  - `"user-profiles-billing-2026-10-01"`

#### Returns

- `BetaProjectTagKey object`

  One tag key the organization defined in claude.ai.

  - `type: "project_tag_key"`

    Object type. Always `project_tag_key`.

    default: project_tag_key

  - `id: string`

    ID of the tag key (prefixed `tkey_`).

  - `allow_any_value: boolean`

    Whether a project can be given a value that is not on the key's list. If `true`, it can be given any valid value except the key's archived listed values. If `false`, it can be given only the key's active listed values.

  - `allow_on_chats_and_sessions: boolean`

    Whether the tag key is also allowed on chats and sessions. Always `false` while the key is archived.

  - `archived_at: string or null`

    RFC 3339 datetime at which the tag key was archived, or `null` while it is active.

    format: date-time

  - `created_at: string`

    RFC 3339 datetime at which the tag key was created.

    format: date-time

  - `key: string`

    The key's name, as it appears in a project's `tags`.

#### Errors

Any method can also return the general [HTTP errors](https://platform.claude.com/docs/en/api/errors?sdk=http).

Each code below is the value of `error.details.error_code` in the response body.

- `cmek_key_disabled` (HTTP status 400)

  The workspace's customer-managed encryption key is disabled or revoked. Re-enable the key, then retry.

- `sandbox_egress_restricted` (HTTP status 403)

  The request came from a Claude sandbox with restricted network access, which is not allowed to make this request. Send it from outside the sandbox, or from a sandbox with unrestricted network access.

#### Example

```bash
curl https://api.anthropic.com/v1/organizations/apps/project_tag_keys/$PROJECT_TAG_KEY_ID \
    -H 'anthropic-version: 2026-10-21' \
    -H 'anthropic-beta: ce-project-tags-2026-10-09' \
    -H "Authorization: Bearer $ANTHROPIC_API_KEY"
```

##### Response (200)

```json
{
  "id": "id",
  "allow_any_value": true,
  "allow_on_chats_and_sessions": true,
  "archived_at": "2019-12-27T18:11:19.117Z",
  "created_at": "2019-12-27T18:11:19.117Z",
  "key": "key",
  "type": "project_tag_key"
}
```

## Apps › Project Tag Keys › Values

### List Project Tag Values

**GET** `/v1/organizations/apps/project_tag_keys/{project_tag_key_id}/values`

List the values on a tag key's list, ordered by their lower-case form.

If the key's `allow_any_value` is `true`, the request returns a `400` with error code `tag_key_not_list`, even if the key still has a list from before it was switched to allow any value.

**Accepted credentials:** an organization-level Admin API key with the `read:project_tags` scope.

Every request must include the beta header `anthropic-beta: ce-project-tags-2026-10-09`. The SDKs and the `ant` CLI send it for you. A request without it, or from an organization that doesn't have access to project tags, returns `404`. The Admin API for project tags is in beta for eligible Claude Enterprise organizations. See [Before you begin](https://platform.claude.com/docs/en/manage-claude/project-tags?sdk=http#before-you-begin).

#### Path parameters

- `project_tag_key_id: string`

  ID of the tag key (prefixed `tkey_`).

#### Query parameters

- `include_archived: optional boolean`

  Whether to include archived values. Defaults to `false`.

  default: false

- `limit: optional number`

  Number of items to return per page.

  Defaults to `20`. Ranges from `1` to `100`.

  default: 20, minimum: 1, maximum: 100

- `page: optional string`

  Cursor from the previous response's `next_page`. Send it with the same `include_archived` and `prefix` as that request. Otherwise, the request returns `400`.

  maxLength: 48000

- `prefix: optional string`

  Only return values that begin with this text, ignoring letter case. Must be 1 to 256 characters.

  minLength: 1, maxLength: 256

#### Headers

- `"anthropic-version": optional string`

  The version of the Claude API you want to use.

  Read more about versioning and our version history [here](https://platform.claude.com/docs/en/api/versioning?sdk=http).

- `"anthropic-beta": array of AnthropicBeta`

  This endpoint is in beta: requests must send `ce-project-tags-2026-10-09` in this header.

  - `string`

  - `"computer-use-2024-10-22"`

  - `"computer-use-2025-01-24"`

  - `"output-128k-2025-02-19"`

  - `"mcp-client-2025-04-04"`

  - `"mcp-client-2025-11-20"`

  - `"dev-full-thinking-2025-05-14"`

  - `"interleaved-thinking-2025-05-14"`

  - `"code-execution-2025-05-22"`

  - `"context-1m-2025-08-07"`

  - `"context-management-2025-06-27"`

  - `"model-context-window-exceeded-2025-08-26"`

  - `"fast-mode-2026-02-01"`

  - `"output-300k-2026-03-24"`

  - `"user-profiles-2026-03-24"`

  - `"user-profiles-2026-08-18"`

  - `"user-profiles-2026-09-04"`

  - `"advisor-tool-2026-03-01"`

  - `"managed-agents-2026-04-01"`

  - `"dreaming-2026-04-21"`

  - `"thinking-token-count-2026-05-13"`

  - `"server-side-fallback-2026-06-01"`

  - `"server-side-fallback-2026-07-01"`

  - `"fallback-credit-2026-06-01"`

  - `"fallback-credit-2026-07-01"`

  - `"agent-memory-2026-07-22"`

  - `"mid-conversation-tool-changes-2026-07-01"`

  - `"compact-2026-01-12"`

  - `"computer-use-2025-11-24"`

  - `"mcp-tunnels-2026-06-22"`

  - `"structured-outputs-2025-11-13"`

  - `"task-budgets-2026-03-13"`

  - `"thinking-display-updates-2026-08-18"`

  - `"mid-conversation-output-config-2026-07-01"`

  - `"thinking-binding-controls-2026-08-01"`

  - `"mid-conversation-system-clear-at-2026-08-21"`

  - `"compact-2026-09-04"`

  - `"inline-tools-2026-09-15"`

  - `"mcp-client-2026-09-15"`

  - `"ce-plugins-2026-09-01"`

  - `"spend-limit-reads-2026-09-26"`

  - `"telemetry-destinations-2026-08-11"`

  - `"webhooks-2026-10-07"`

  - `"admin-user-sign-out-2026-10-08"`

  - `"message-threads-2026-08-12"`

  - `"analytics-usage-cost-2026-08-24"`

  - `"experimental-claude-tag-2026-10-21"`

  - `"admin-ip-allowlist-2026-10-22"`

  - `"ce-claude-code-managed-settings-2026-10-06"`

  - `"ce-connectors-2026-09-16"`

  - `"ce-project-tags-2026-10-09"`

  - `"efs-2026-10-01"`

  - `"google-managed-data-controls-2026-09-01"`

  - `"mcp-client-2026-11-21"`

  - `"platform-efs-attestation-2026-11-05"`

  - `"resumption-2026-10-08"`

  - `"thinking-display-titles-2026-12-01"`

  - `"user-profiles-billing-2026-10-01"`

#### Returns

- `data: array of BetaProjectTagValue`

  Listed values on this page, ordered by their lower-case form.

  - `type: "project_tag_value"`

    Object type. Always `project_tag_value`.

    default: project_tag_value

  - `archived_at: string or null`

    RFC 3339 datetime at which the value was archived, or `null` while it is active.

    format: date-time

  - `created_at: string`

    RFC 3339 datetime at which the tag key first had this value, whether it was added to the list or set on a project.

    format: date-time

  - `project_tag_key_id: string`

    ID of the tag key the value belongs to (prefixed `tkey_`).

  - `value: string`

    The value's text. Unique within its tag key and matched exactly, including letter case.

- `next_page: string or null`

  Opaque cursor for the next page, or `null` if there are no more results. Pass it as `page`.

#### Errors

Any method can also return the general [HTTP errors](https://platform.claude.com/docs/en/api/errors?sdk=http).

Each code below is the value of `error.details.error_code` in the response body.

- `cmek_key_disabled` (HTTP status 400)

  The workspace's customer-managed encryption key is disabled or revoked. Re-enable the key, then retry.

- `tag_key_not_list` (HTTP status 400)

  The tag key accepts any value, so this API does not list its values or add values to it. An owner can switch it to a list in claude.ai's settings.

- `sandbox_egress_restricted` (HTTP status 403)

  The request came from a Claude sandbox with restricted network access, which is not allowed to make this request. Send it from outside the sandbox, or from a sandbox with unrestricted network access.

#### Example

```bash
curl https://api.anthropic.com/v1/organizations/apps/project_tag_keys/$PROJECT_TAG_KEY_ID/values \
    -H 'anthropic-version: 2026-10-21' \
    -H 'anthropic-beta: ce-project-tags-2026-10-09' \
    -H "Authorization: Bearer $ANTHROPIC_API_KEY"
```

##### Response (200)

```json
{
  "data": [
    {
      "archived_at": "2019-12-27T18:11:19.117Z",
      "created_at": "2019-12-27T18:11:19.117Z",
      "project_tag_key_id": "project_tag_key_id",
      "type": "project_tag_value",
      "value": "value"
    }
  ],
  "next_page": "next_page"
}
```

### Add Project Tag Value

**POST** `/v1/organizations/apps/project_tag_keys/{project_tag_key_id}/values`

Add a value to a tag key's list. A value that's already on the list is returned unchanged. If it's archived, it stays archived, so check `archived_at` in the response.

If the key's `allow_any_value` is `true`, the request returns a `400` with error code `tag_key_not_list`. If the key is archived, it returns a `400` with error code `tag_key_archived`.

**Accepted credentials:** an organization-level Admin API key with the `write:project_tags` scope.

Every request must include the beta header `anthropic-beta: ce-project-tags-2026-10-09`. The SDKs and the `ant` CLI send it for you. A request without it, or from an organization that doesn't have access to project tags, returns `404`. The Admin API for project tags is in beta for eligible Claude Enterprise organizations. See [Before you begin](https://platform.claude.com/docs/en/manage-claude/project-tags?sdk=http#before-you-begin).

A write that returns `503` may have applied. Retrying it is safe.

#### Path parameters

- `project_tag_key_id: string`

  ID of the tag key (prefixed `tkey_`).

#### Headers

- `"anthropic-version": optional string`

  The version of the Claude API you want to use.

  Read more about versioning and our version history [here](https://platform.claude.com/docs/en/api/versioning?sdk=http).

- `"anthropic-beta": array of AnthropicBeta`

  This endpoint is in beta: requests must send `ce-project-tags-2026-10-09` in this header.

  - `string`

  - `"computer-use-2024-10-22"`

  - `"computer-use-2025-01-24"`

  - `"output-128k-2025-02-19"`

  - `"mcp-client-2025-04-04"`

  - `"mcp-client-2025-11-20"`

  - `"dev-full-thinking-2025-05-14"`

  - `"interleaved-thinking-2025-05-14"`

  - `"code-execution-2025-05-22"`

  - `"context-1m-2025-08-07"`

  - `"context-management-2025-06-27"`

  - `"model-context-window-exceeded-2025-08-26"`

  - `"fast-mode-2026-02-01"`

  - `"output-300k-2026-03-24"`

  - `"user-profiles-2026-03-24"`

  - `"user-profiles-2026-08-18"`

  - `"user-profiles-2026-09-04"`

  - `"advisor-tool-2026-03-01"`

  - `"managed-agents-2026-04-01"`

  - `"dreaming-2026-04-21"`

  - `"thinking-token-count-2026-05-13"`

  - `"server-side-fallback-2026-06-01"`

  - `"server-side-fallback-2026-07-01"`

  - `"fallback-credit-2026-06-01"`

  - `"fallback-credit-2026-07-01"`

  - `"agent-memory-2026-07-22"`

  - `"mid-conversation-tool-changes-2026-07-01"`

  - `"compact-2026-01-12"`

  - `"computer-use-2025-11-24"`

  - `"mcp-tunnels-2026-06-22"`

  - `"structured-outputs-2025-11-13"`

  - `"task-budgets-2026-03-13"`

  - `"thinking-display-updates-2026-08-18"`

  - `"mid-conversation-output-config-2026-07-01"`

  - `"thinking-binding-controls-2026-08-01"`

  - `"mid-conversation-system-clear-at-2026-08-21"`

  - `"compact-2026-09-04"`

  - `"inline-tools-2026-09-15"`

  - `"mcp-client-2026-09-15"`

  - `"ce-plugins-2026-09-01"`

  - `"spend-limit-reads-2026-09-26"`

  - `"telemetry-destinations-2026-08-11"`

  - `"webhooks-2026-10-07"`

  - `"admin-user-sign-out-2026-10-08"`

  - `"message-threads-2026-08-12"`

  - `"analytics-usage-cost-2026-08-24"`

  - `"experimental-claude-tag-2026-10-21"`

  - `"admin-ip-allowlist-2026-10-22"`

  - `"ce-claude-code-managed-settings-2026-10-06"`

  - `"ce-connectors-2026-09-16"`

  - `"ce-project-tags-2026-10-09"`

  - `"efs-2026-10-01"`

  - `"google-managed-data-controls-2026-09-01"`

  - `"mcp-client-2026-11-21"`

  - `"platform-efs-attestation-2026-11-05"`

  - `"resumption-2026-10-08"`

  - `"thinking-display-titles-2026-12-01"`

  - `"user-profiles-billing-2026-10-01"`

#### Body parameters

- `value: string`

  The value to add, 1 to 256 characters. A value that's already on the list, compared exactly and case-sensitively, is returned unchanged. If it's archived, it stays archived, so check `archived_at` in the response.

  minLength: 1, maxLength: 256

#### Returns

- `BetaProjectTagValue object`

  One of a tag key's listed values.

  - `type: "project_tag_value"`

    Object type. Always `project_tag_value`.

    default: project_tag_value

  - `archived_at: string or null`

    RFC 3339 datetime at which the value was archived, or `null` while it is active.

    format: date-time

  - `created_at: string`

    RFC 3339 datetime at which the tag key first had this value, whether it was added to the list or set on a project.

    format: date-time

  - `project_tag_key_id: string`

    ID of the tag key the value belongs to (prefixed `tkey_`).

  - `value: string`

    The value's text. Unique within its tag key and matched exactly, including letter case.

#### Errors

Any method can also return the general [HTTP errors](https://platform.claude.com/docs/en/api/errors?sdk=http).

Each code below is the value of `error.details.error_code` in the response body.

- `cmek_key_disabled` (HTTP status 400)

  The workspace's customer-managed encryption key is disabled or revoked. Re-enable the key, then retry.

- `invalid_tag_value` (HTTP status 400)

  A tag value is not a string of 1 to 256 characters with no leading or trailing whitespace, no `anthropic:` prefix in any letter case, and no control, line-break, invisible or blank-looking characters. A project's tags also take `null`, which removes a key's value.

- `tag_key_archived` (HTTP status 400)

  The tag key is archived. Values cannot be added to it, and a project's value for it can only be removed or sent back unchanged.

- `tag_key_not_list` (HTTP status 400)

  The tag key accepts any value, so this API does not list its values or add values to it. An owner can switch it to a list in claude.ai's settings.

- `too_many_listed_tag_values` (HTTP status 400)

  The tag key already has the maximum number of active values on its list. Archive values in claude.ai's settings first.

- `sandbox_egress_restricted` (HTTP status 403)

  The request came from a Claude sandbox with restricted network access, which is not allowed to make this request. Send it from outside the sandbox, or from a sandbox with unrestricted network access.

#### Example

```bash
curl https://api.anthropic.com/v1/organizations/apps/project_tag_keys/$PROJECT_TAG_KEY_ID/values \
    -H 'Content-Type: application/json' \
    -H 'anthropic-version: 2026-10-21' \
    -H 'anthropic-beta: ce-project-tags-2026-10-09' \
    -H "Authorization: Bearer $ANTHROPIC_API_KEY" \
    -d '{
          "value": "x"
        }'
```

##### Response (200)

```json
{
  "archived_at": "2019-12-27T18:11:19.117Z",
  "created_at": "2019-12-27T18:11:19.117Z",
  "project_tag_key_id": "project_tag_key_id",
  "type": "project_tag_value",
  "value": "value"
}
```

## Apps › Projects › Tags

### Get Project Tags

**GET** `/v1/organizations/apps/projects/{claude_project_id}/tags`

Retrieve a project's tags.

Not every project can have tags. See [Which projects can have tags](https://platform.claude.com/docs/en/manage-claude/project-tags?sdk=http#which-projects-can-have-tags).

**Accepted credentials:** an organization-level Admin API key with the `read:project_tags` scope.

Every request must include the beta header `anthropic-beta: ce-project-tags-2026-10-09`. The SDKs and the `ant` CLI send it for you. A request without it, or from an organization that doesn't have access to project tags, returns `404`. The Admin API for project tags is in beta for eligible Claude Enterprise organizations. See [Before you begin](https://platform.claude.com/docs/en/manage-claude/project-tags?sdk=http#before-you-begin).

#### Path parameters

- `claude_project_id: string`

  ID of the project. Treat it as an opaque string. These endpoints don't list projects. To get the ID, see [Find a project's ID](https://platform.claude.com/docs/en/manage-claude/project-tags?sdk=http#find-a-projects-id).

#### Headers

- `"anthropic-version": optional string`

  The version of the Claude API you want to use.

  Read more about versioning and our version history [here](https://platform.claude.com/docs/en/api/versioning?sdk=http).

- `"anthropic-beta": array of AnthropicBeta`

  This endpoint is in beta: requests must send `ce-project-tags-2026-10-09` in this header.

  - `string`

  - `"computer-use-2024-10-22"`

  - `"computer-use-2025-01-24"`

  - `"output-128k-2025-02-19"`

  - `"mcp-client-2025-04-04"`

  - `"mcp-client-2025-11-20"`

  - `"dev-full-thinking-2025-05-14"`

  - `"interleaved-thinking-2025-05-14"`

  - `"code-execution-2025-05-22"`

  - `"context-1m-2025-08-07"`

  - `"context-management-2025-06-27"`

  - `"model-context-window-exceeded-2025-08-26"`

  - `"fast-mode-2026-02-01"`

  - `"output-300k-2026-03-24"`

  - `"user-profiles-2026-03-24"`

  - `"user-profiles-2026-08-18"`

  - `"user-profiles-2026-09-04"`

  - `"advisor-tool-2026-03-01"`

  - `"managed-agents-2026-04-01"`

  - `"dreaming-2026-04-21"`

  - `"thinking-token-count-2026-05-13"`

  - `"server-side-fallback-2026-06-01"`

  - `"server-side-fallback-2026-07-01"`

  - `"fallback-credit-2026-06-01"`

  - `"fallback-credit-2026-07-01"`

  - `"agent-memory-2026-07-22"`

  - `"mid-conversation-tool-changes-2026-07-01"`

  - `"compact-2026-01-12"`

  - `"computer-use-2025-11-24"`

  - `"mcp-tunnels-2026-06-22"`

  - `"structured-outputs-2025-11-13"`

  - `"task-budgets-2026-03-13"`

  - `"thinking-display-updates-2026-08-18"`

  - `"mid-conversation-output-config-2026-07-01"`

  - `"thinking-binding-controls-2026-08-01"`

  - `"mid-conversation-system-clear-at-2026-08-21"`

  - `"compact-2026-09-04"`

  - `"inline-tools-2026-09-15"`

  - `"mcp-client-2026-09-15"`

  - `"ce-plugins-2026-09-01"`

  - `"spend-limit-reads-2026-09-26"`

  - `"telemetry-destinations-2026-08-11"`

  - `"webhooks-2026-10-07"`

  - `"admin-user-sign-out-2026-10-08"`

  - `"message-threads-2026-08-12"`

  - `"analytics-usage-cost-2026-08-24"`

  - `"experimental-claude-tag-2026-10-21"`

  - `"admin-ip-allowlist-2026-10-22"`

  - `"ce-claude-code-managed-settings-2026-10-06"`

  - `"ce-connectors-2026-09-16"`

  - `"ce-project-tags-2026-10-09"`

  - `"efs-2026-10-01"`

  - `"google-managed-data-controls-2026-09-01"`

  - `"mcp-client-2026-11-21"`

  - `"platform-efs-attestation-2026-11-05"`

  - `"resumption-2026-10-08"`

  - `"thinking-display-titles-2026-12-01"`

  - `"user-profiles-billing-2026-10-01"`

#### Returns

- `BetaProjectTags object`

  A project's tags.

  - `type: "project_tags"`

    Object type. Always `project_tags`.

    default: project_tags

  - `claude_project_id: string`

    The project's ID. Treat it as an opaque string.

  - `tags: map[string]`

    The project's tags. Each name is a tag key's `key`, and each value is the project's value for that key. Archived keys are included. A key with no value is absent, and the object is empty when the project has no tags.

#### Errors

Any method can also return the general [HTTP errors](https://platform.claude.com/docs/en/api/errors?sdk=http).

Each code below is the value of `error.details.error_code` in the response body.

- `cmek_key_disabled` (HTTP status 400)

  The workspace's customer-managed encryption key is disabled or revoked. Re-enable the key, then retry.

- `sandbox_egress_restricted` (HTTP status 403)

  The request came from a Claude sandbox with restricted network access, which is not allowed to make this request. Send it from outside the sandbox, or from a sandbox with unrestricted network access.

#### Example

```bash
curl https://api.anthropic.com/v1/organizations/apps/projects/$CLAUDE_PROJECT_ID/tags \
    -H 'anthropic-version: 2026-10-21' \
    -H 'anthropic-beta: ce-project-tags-2026-10-09' \
    -H "Authorization: Bearer $ANTHROPIC_API_KEY"
```

##### Response (200)

```json
{
  "claude_project_id": "claude_project_id",
  "tags": {
    "foo": "string"
  },
  "type": "project_tags"
}
```

### Update Project Tags

**POST** `/v1/organizations/apps/projects/{claude_project_id}/tags`

Set or remove a project's tags, merging the changes into the tags it has. Values for keys you don't name are kept.

Not every project can have tags. See [Which projects can have tags](https://platform.claude.com/docs/en/manage-claude/project-tags?sdk=http#which-projects-can-have-tags).

A tag set with an upgraded project's classic ID stays on the classic project and doesn't reach the upgraded project.

On the project that the request names, all of the changes apply, or none do. A project can have values for at most 16 tag keys, archived keys included. The limit applies to the result, so one request can remove a tag and add another.

**Accepted credentials:** an organization-level Admin API key with the `write:project_tags` scope.

Every request must include the beta header `anthropic-beta: ce-project-tags-2026-10-09`. The SDKs and the `ant` CLI send it for you. A request without it, or from an organization that doesn't have access to project tags, returns `404`. The Admin API for project tags is in beta for eligible Claude Enterprise organizations. See [Before you begin](https://platform.claude.com/docs/en/manage-claude/project-tags?sdk=http#before-you-begin).

A write that returns `503` may have applied. Retrying it is safe.

#### Path parameters

- `claude_project_id: string`

  ID of the project. Treat it as an opaque string. These endpoints don't list projects. To get the ID, see [Find a project's ID](https://platform.claude.com/docs/en/manage-claude/project-tags?sdk=http#find-a-projects-id).

#### Headers

- `"anthropic-version": optional string`

  The version of the Claude API you want to use.

  Read more about versioning and our version history [here](https://platform.claude.com/docs/en/api/versioning?sdk=http).

- `"anthropic-beta": array of AnthropicBeta`

  This endpoint is in beta: requests must send `ce-project-tags-2026-10-09` in this header.

  - `string`

  - `"computer-use-2024-10-22"`

  - `"computer-use-2025-01-24"`

  - `"output-128k-2025-02-19"`

  - `"mcp-client-2025-04-04"`

  - `"mcp-client-2025-11-20"`

  - `"dev-full-thinking-2025-05-14"`

  - `"interleaved-thinking-2025-05-14"`

  - `"code-execution-2025-05-22"`

  - `"context-1m-2025-08-07"`

  - `"context-management-2025-06-27"`

  - `"model-context-window-exceeded-2025-08-26"`

  - `"fast-mode-2026-02-01"`

  - `"output-300k-2026-03-24"`

  - `"user-profiles-2026-03-24"`

  - `"user-profiles-2026-08-18"`

  - `"user-profiles-2026-09-04"`

  - `"advisor-tool-2026-03-01"`

  - `"managed-agents-2026-04-01"`

  - `"dreaming-2026-04-21"`

  - `"thinking-token-count-2026-05-13"`

  - `"server-side-fallback-2026-06-01"`

  - `"server-side-fallback-2026-07-01"`

  - `"fallback-credit-2026-06-01"`

  - `"fallback-credit-2026-07-01"`

  - `"agent-memory-2026-07-22"`

  - `"mid-conversation-tool-changes-2026-07-01"`

  - `"compact-2026-01-12"`

  - `"computer-use-2025-11-24"`

  - `"mcp-tunnels-2026-06-22"`

  - `"structured-outputs-2025-11-13"`

  - `"task-budgets-2026-03-13"`

  - `"thinking-display-updates-2026-08-18"`

  - `"mid-conversation-output-config-2026-07-01"`

  - `"thinking-binding-controls-2026-08-01"`

  - `"mid-conversation-system-clear-at-2026-08-21"`

  - `"compact-2026-09-04"`

  - `"inline-tools-2026-09-15"`

  - `"mcp-client-2026-09-15"`

  - `"ce-plugins-2026-09-01"`

  - `"spend-limit-reads-2026-09-26"`

  - `"telemetry-destinations-2026-08-11"`

  - `"webhooks-2026-10-07"`

  - `"admin-user-sign-out-2026-10-08"`

  - `"message-threads-2026-08-12"`

  - `"analytics-usage-cost-2026-08-24"`

  - `"experimental-claude-tag-2026-10-21"`

  - `"admin-ip-allowlist-2026-10-22"`

  - `"ce-claude-code-managed-settings-2026-10-06"`

  - `"ce-connectors-2026-09-16"`

  - `"ce-project-tags-2026-10-09"`

  - `"efs-2026-10-01"`

  - `"google-managed-data-controls-2026-09-01"`

  - `"mcp-client-2026-11-21"`

  - `"platform-efs-attestation-2026-11-05"`

  - `"resumption-2026-10-08"`

  - `"thinking-display-titles-2026-12-01"`

  - `"user-profiles-billing-2026-10-01"`

#### Body parameters

- `tags: map[string]`

  Changes to merge into the project's tags, at most 64 tag keys. Each name must match a tag key's `key` exactly, including letter case. A string of 1 to 256 characters sets or replaces the tag key's value, and `null` removes it. Tag keys that you don't name keep their values, and `{}` changes nothing.

#### Returns

- `BetaProjectTags object`

  A project's tags.

  - `type: "project_tags"`

    Object type. Always `project_tags`.

    default: project_tags

  - `claude_project_id: string`

    The project's ID. Treat it as an opaque string.

  - `tags: map[string]`

    The project's tags. Each name is a tag key's `key`, and each value is the project's value for that key. Archived keys are included. A key with no value is absent, and the object is empty when the project has no tags.

#### Errors

Any method can also return the general [HTTP errors](https://platform.claude.com/docs/en/api/errors?sdk=http).

Each code below is the value of `error.details.error_code` in the response body.

- `cmek_key_disabled` (HTTP status 400)

  The workspace's customer-managed encryption key is disabled or revoked. Re-enable the key, then retry.

- `invalid_tag_value` (HTTP status 400)

  A tag value is not a string of 1 to 256 characters with no leading or trailing whitespace, no `anthropic:` prefix in any letter case, and no control, line-break, invisible or blank-looking characters. A project's tags also take `null`, which removes a key's value.

- `tag_key_archived` (HTTP status 400)

  The tag key is archived. Values cannot be added to it, and a project's value for it can only be removed or sent back unchanged.

- `tag_value_archived` (HTTP status 400)

  The tag key accepts any value except the archived values on its list, and this is one of them, so only a project that already has it can keep it. Use another value.

- `tag_value_not_on_list` (HTTP status 400)

  The tag key accepts only its active listed values, or the value the project already has. Add the value to the list first; an archived value must be made active again in claude.ai's settings.

- `too_many_unlisted_tag_values` (HTTP status 400)

  The tag key accepts any value and has reached its limit of different values that are not on its list. Use a value it has had before, use another tag key, or have an owner switch it to a list in claude.ai's settings and add the value to the list.

- `unknown_tag_key` (HTTP status 400)

  A key in `tags` does not exactly match the name of one of the organization's tag keys (case-sensitive).

- `sandbox_egress_restricted` (HTTP status 403)

  The request came from a Claude sandbox with restricted network access, which is not allowed to make this request. Send it from outside the sandbox, or from a sandbox with unrestricted network access.

#### Example

```bash
curl https://api.anthropic.com/v1/organizations/apps/projects/$CLAUDE_PROJECT_ID/tags \
    -H 'Content-Type: application/json' \
    -H 'anthropic-version: 2026-10-21' \
    -H 'anthropic-beta: ce-project-tags-2026-10-09' \
    -H "Authorization: Bearer $ANTHROPIC_API_KEY" \
    -d '{
          "tags": {
            "foo": "x"
          }
        }'
```

##### Response (200)

```json
{
  "claude_project_id": "claude_project_id",
  "tags": {
    "foo": "string"
  },
  "type": "project_tags"
}
```