---
title: Archive a Credential
url: https://platform.claude.com/docs/en/api/beta/vaults/credentials/archive
---

# Archive a Credential

**POST** `/v1/vaults/{vault_id}/credentials/{credential_id}/archive`

Archive a Credential

## Path parameters

- `vault_id: string`

  Identifier of the vault containing the credential.

- `credential_id: string`

  Unique identifier of the credential to archive.

## Headers

- `"anthropic-version": optional string`

  The version of the Claude API you want to use.

  Read more about versioning and our version history [here](https://platform.claude.com/docs/en/api/versioning?sdk=http).

- `"anthropic-beta": optional array of AnthropicBeta`

  This endpoint is in beta: requests must send `managed-agents-2026-04-01` in this header.

  - `string`

  - `"computer-use-2024-10-22"`

  - `"computer-use-2025-01-24"`

  - `"output-128k-2025-02-19"`

  - `"mcp-client-2025-04-04"`

  - `"mcp-client-2025-11-20"`

  - `"dev-full-thinking-2025-05-14"`

  - `"interleaved-thinking-2025-05-14"`

  - `"code-execution-2025-05-22"`

  - `"context-1m-2025-08-07"`

  - `"context-management-2025-06-27"`

  - `"model-context-window-exceeded-2025-08-26"`

  - `"fast-mode-2026-02-01"`

  - `"output-300k-2026-03-24"`

  - `"user-profiles-2026-03-24"`

  - `"user-profiles-2026-08-18"`

  - `"user-profiles-2026-09-04"`

  - `"advisor-tool-2026-03-01"`

  - `"managed-agents-2026-04-01"`

  - `"dreaming-2026-04-21"`

  - `"thinking-token-count-2026-05-13"`

  - `"server-side-fallback-2026-06-01"`

  - `"server-side-fallback-2026-07-01"`

  - `"fallback-credit-2026-06-01"`

  - `"fallback-credit-2026-07-01"`

  - `"agent-memory-2026-07-22"`

  - `"mid-conversation-tool-changes-2026-07-01"`

  - `"compact-2026-01-12"`

  - `"computer-use-2025-11-24"`

  - `"mcp-tunnels-2026-06-22"`

  - `"structured-outputs-2025-11-13"`

  - `"task-budgets-2026-03-13"`

  - `"thinking-display-updates-2026-08-18"`

  - `"mid-conversation-output-config-2026-07-01"`

  - `"thinking-binding-controls-2026-08-01"`

  - `"mid-conversation-system-clear-at-2026-08-21"`

  - `"compact-2026-09-04"`

  - `"inline-tools-2026-09-15"`

  - `"mcp-client-2026-09-15"`

  - `"ce-plugins-2026-09-01"`

  - `"spend-limit-reads-2026-09-26"`

  - `"telemetry-destinations-2026-08-11"`

  - `"webhooks-2026-10-07"`

  - `"admin-user-sign-out-2026-10-08"`

  - `"message-threads-2026-08-12"`

  - `"analytics-usage-cost-2026-08-24"`

  - `"experimental-claude-tag-2026-10-21"`

  - `"admin-ip-allowlist-2026-10-22"`

  - `"ce-claude-code-managed-settings-2026-10-06"`

  - `"ce-connectors-2026-09-16"`

  - `"ce-project-tags-2026-10-09"`

  - `"efs-2026-10-01"`

  - `"google-managed-data-controls-2026-09-01"`

  - `"mcp-client-2026-11-21"`

  - `"platform-efs-attestation-2026-11-05"`

  - `"resumption-2026-10-08"`

  - `"thinking-display-titles-2026-12-01"`

  - `"user-profiles-billing-2026-10-01"`

- `"anthropic-workspace-id": optional string`

  Optional header to select the Workspace for this request. The value is a Workspace ID (for example, `wrkspc_011CZkZaBF1tNoB5wlCeusgy`).

  Only needed for credentials that can act on more than one Workspace. A credential that belongs to a specific Workspace may omit it; if sent, it must match that Workspace.

## Returns

- `BetaManagedAgentsCredential object`

  A credential stored in a vault. Sensitive fields are never returned in responses.

  - `type: "vault_credential"`

  - `id: string`

    The unique ID of the credential (`vcrd_...`).

  - `archived_at: string or null`

    When the credential was archived. Null if not archived.

    format: date-time

  - `auth: BetaManagedAgentsMCPOAuthAuthResponse or BetaManagedAgentsStaticBearerAuthResponse or BetaManagedAgentsEnvironmentVariableAuthResponse`

    Authentication configuration for this credential.

    - `BetaManagedAgentsMCPOAuthAuthResponse object`

      OAuth credential details for an MCP server.

      - `type: "mcp_oauth"`

      - `mcp_server_url: string`

        URL of the MCP server this credential authenticates against.

      - `expires_at: optional string or null`

        When the credential's access token expires, in RFC 3339. Absent if the expiry isn't known.

        format: date-time

      - `refresh: optional BetaManagedAgentsMCPOAuthRefreshResponse or null`

        Refresh token configuration, if the credential supports token refresh.

        - `client_id: string`

          The OAuth client ID used when refreshing the access token.

        - `token_endpoint: string`

          Token endpoint URL used to refresh the access token.

        - `token_endpoint_auth: BetaManagedAgentsTokenEndpointAuthNoneResponse or BetaManagedAgentsTokenEndpointAuthBasicResponse or BetaManagedAgentsTokenEndpointAuthPostResponse`

          - `BetaManagedAgentsTokenEndpointAuthNoneResponse object`

            Token endpoint requires no client authentication.

            - `type: "none"`

          - `BetaManagedAgentsTokenEndpointAuthBasicResponse object`

            Token endpoint uses HTTP Basic authentication with client credentials.

            - `type: "client_secret_basic"`

          - `BetaManagedAgentsTokenEndpointAuthPostResponse object`

            Token endpoint uses POST body authentication with client credentials.

            - `type: "client_secret_post"`

        - `resource: optional string or null`

          OAuth resource indicator.

        - `scope: optional string or null`

          OAuth scope for the refresh request.

    - `BetaManagedAgentsStaticBearerAuthResponse object`

      Static bearer token credential details for an MCP server.

      - `type: "static_bearer"`

      - `mcp_server_url: string`

        URL of the MCP server this credential authenticates against.

    - `BetaManagedAgentsEnvironmentVariableAuthResponse object`

      Environment variable credential details. The secret value is never returned.

      - `type: "environment_variable"`

      - `injection_location: BetaManagedAgentsInjectionLocationResponse`

        Where in the outbound request the secret value is substituted.

        - `body: boolean`

          Whether the placeholder is substituted in the request body.

        - `header: boolean`

          Whether the placeholder is substituted in request header values.

      - `networking: BetaManagedAgentsUnrestrictedCredentialNetworkingResponse or BetaManagedAgentsLimitedCredentialNetworkingResponse`

        Outbound hosts the secret value is substituted on.

        - `BetaManagedAgentsUnrestrictedCredentialNetworkingResponse object`

          The secret is substituted on any host the session's Environment network policy permits egress to.

          - `type: "unrestricted"`

        - `BetaManagedAgentsLimitedCredentialNetworkingResponse object`

          The secret is substituted only on requests to the listed hosts.

          - `type: "limited"`

          - `allowed_hosts: array of string`

            The destination hosts of the outbound requests that the credential's secret is substituted into.

            An entry matches the request host exactly. An entry such as `*.example.com` matches any subdomain of `example.com` but not `example.com` itself.

      - `secret_name: string`

        Name of the environment variable.

  - `created_at: string`

    A timestamp in RFC 3339 format

    format: date-time

  - `metadata: map[string]`

    Arbitrary key-value metadata attached to the credential.

  - `updated_at: string`

    A timestamp in RFC 3339 format

    format: date-time

  - `vault_id: string`

    Identifier of the vault this credential belongs to.

  - `display_name: optional string or null`

    Human-readable name for the credential.

## Example

```bash
curl https://api.anthropic.com/v1/vaults/$VAULT_ID/credentials/$CREDENTIAL_ID/archive \
    -X POST \
    -H 'Content-Length: 0' \
    -H 'anthropic-version: 2026-10-21' \
    -H 'anthropic-beta: managed-agents-2026-04-01' \
    -H "Authorization: Bearer $ANTHROPIC_API_KEY"
```

### Response (200)

```json
{
  "id": "vcrd_011CZkZEMt8gZan2iYPQfSkw",
  "archived_at": null,
  "auth": {
    "mcp_server_url": "https://example-server.modelcontextprotocol.io/sse",
    "type": "static_bearer"
  },
  "created_at": "2026-03-15T10:00:00Z",
  "metadata": {
    "environment": "production"
  },
  "type": "vault_credential",
  "updated_at": "2026-03-15T10:00:00Z",
  "vault_id": "vlt_011CZkZDLs7fYzm1hXNPeRjv",
  "display_name": "Example credential"
}
```

## Example (Claude Platform on AWS)

```bash
curl https://aws-external-anthropic.$AWS_REGION.api.aws/v1/vaults/$VAULT_ID/credentials/$CREDENTIAL_ID/archive \
    -X POST \
    -H 'anthropic-version: 2026-10-21' \
    -H 'anthropic-beta: managed-agents-2026-04-01' \
    --aws-sigv4 "aws:amz:$AWS_REGION:aws-external-anthropic" \
    --user "$AWS_ACCESS_KEY_ID:$AWS_SECRET_ACCESS_KEY" \
    -H "x-amz-security-token: $AWS_SESSION_TOKEN" \
    -H "anthropic-workspace-id: $ANTHROPIC_AWS_WORKSPACE_ID"
```

## Example (Google Cloud, Anthropic managed)

```bash
curl https://claude.googleapis.com/v1/projects/$ANTHROPIC_GOOGLE_CLOUD_PROJECT/locations/global/workspaces/$ANTHROPIC_GOOGLE_CLOUD_WORKSPACE_ID/invoke/v1/vaults/$VAULT_ID/credentials/$CREDENTIAL_ID/archive \
    -X POST \
    -H 'Content-Length: 0' \
    -H 'anthropic-version: 2026-10-21' \
    -H 'anthropic-beta: managed-agents-2026-04-01' \
    -H "Authorization: Bearer $(gcloud auth application-default print-access-token)"
```