---
title: Archive a Dream
url: https://platform.claude.com/docs/en/api/beta/dreams/archive
---

# Archive a Dream

**POST** `/v1/dreams/{dream_id}/archive`

Hide a `completed`, `failed`, or `canceled` dream from the default list of dreams.

Archiving a `pending` or `running` dream returns a 400 error, so cancel it first. Archiving an archived dream returns it unchanged. An archived dream can still be fetched by ID. Archiving can't be undone.

See the [Dreams guide](https://platform.claude.com/docs/en/managed-agents/dreams?sdk=http#archive-a-dream) to learn more about archiving dreams.

## Path parameters

- `dream_id: string`

  The ID of the dream to archive (`drm_...`).

## Headers

- `"anthropic-version": optional string`

  The version of the Claude API you want to use.

  Read more about versioning and our version history [here](https://platform.claude.com/docs/en/api/versioning?sdk=http).

- `"anthropic-beta": optional array of AnthropicBeta`

  This endpoint is in beta: requests must send `dreaming-2026-04-21` in this header.

  - `string`

  - `"computer-use-2024-10-22"`

  - `"computer-use-2025-01-24"`

  - `"output-128k-2025-02-19"`

  - `"mcp-client-2025-04-04"`

  - `"mcp-client-2025-11-20"`

  - `"dev-full-thinking-2025-05-14"`

  - `"interleaved-thinking-2025-05-14"`

  - `"code-execution-2025-05-22"`

  - `"context-1m-2025-08-07"`

  - `"context-management-2025-06-27"`

  - `"model-context-window-exceeded-2025-08-26"`

  - `"fast-mode-2026-02-01"`

  - `"output-300k-2026-03-24"`

  - `"user-profiles-2026-03-24"`

  - `"user-profiles-2026-08-18"`

  - `"user-profiles-2026-09-04"`

  - `"advisor-tool-2026-03-01"`

  - `"managed-agents-2026-04-01"`

  - `"dreaming-2026-04-21"`

  - `"thinking-token-count-2026-05-13"`

  - `"server-side-fallback-2026-06-01"`

  - `"server-side-fallback-2026-07-01"`

  - `"fallback-credit-2026-06-01"`

  - `"fallback-credit-2026-07-01"`

  - `"agent-memory-2026-07-22"`

  - `"mid-conversation-tool-changes-2026-07-01"`

  - `"compact-2026-01-12"`

  - `"computer-use-2025-11-24"`

  - `"mcp-tunnels-2026-06-22"`

  - `"structured-outputs-2025-11-13"`

  - `"task-budgets-2026-03-13"`

  - `"thinking-display-updates-2026-08-18"`

  - `"mid-conversation-output-config-2026-07-01"`

  - `"thinking-binding-controls-2026-08-01"`

  - `"mid-conversation-system-clear-at-2026-08-21"`

  - `"compact-2026-09-04"`

  - `"inline-tools-2026-09-15"`

  - `"mcp-client-2026-09-15"`

  - `"ce-plugins-2026-09-01"`

  - `"spend-limit-reads-2026-09-26"`

  - `"telemetry-destinations-2026-08-11"`

  - `"webhooks-2026-10-07"`

  - `"admin-user-sign-out-2026-10-08"`

  - `"message-threads-2026-08-12"`

  - `"analytics-usage-cost-2026-08-24"`

  - `"experimental-claude-tag-2026-10-21"`

  - `"admin-ip-allowlist-2026-10-22"`

  - `"ce-claude-code-managed-settings-2026-10-06"`

  - `"ce-connectors-2026-09-16"`

  - `"ce-project-tags-2026-10-09"`

  - `"efs-2026-10-01"`

  - `"google-managed-data-controls-2026-09-01"`

  - `"mcp-client-2026-11-21"`

  - `"platform-efs-attestation-2026-11-05"`

  - `"resumption-2026-10-08"`

  - `"thinking-display-titles-2026-12-01"`

  - `"user-profiles-billing-2026-10-01"`

- `"anthropic-workspace-id": optional string`

  Optional header to select the Workspace for this request. The value is a Workspace ID (for example, `wrkspc_011CZkZaBF1tNoB5wlCeusgy`).

  Only needed for credentials that can act on more than one Workspace. A credential that belongs to a specific Workspace may omit it; if sent, it must match that Workspace.

## Returns

- `BetaDream object`

  An asynchronous job that reads a memory store and past sessions, then writes a reorganized version of that memory store.

  By default the dream writes its result to a new memory store and doesn't change the input memory store. With `output_behavior` set to `update_existing`, it writes its result into the input memory store instead.

  The Dreams API is in research preview: the request and response shapes are volatile and may change without the deprecation period that applies to stable endpoints.

  See the [Dreams guide](https://platform.claude.com/docs/en/managed-agents/dreams?sdk=http#how-it-works) for what a dream reads and produces.

  - `type: "dream"`

  - `id: string`

    The unique ID of the dream (`drm_...`).

  - `archived_at: string or null`

    When the dream was archived, in RFC 3339, or `null` if it hasn't been archived.

    format: date-time

  - `created_at: string`

    When the dream was created, in RFC 3339.

    Lists of dreams are sorted by this time, newest first.

    format: date-time

  - `ended_at: string or null`

    When the dream reached `completed`, `failed`, or `canceled`, in RFC 3339, or `null` if it is still `pending` or `running`.

    format: date-time

  - `error: BetaDreamErrorObject or null`

    Why the dream failed, or `null` if `status` isn't `failed`.

    - `type: string`

      A code for why the dream failed, such as `timeout` or `internal_error`.

      The [Dreams guide](https://platform.claude.com/docs/en/managed-agents/dreams?sdk=http#errors) lists common error codes and when they occur.

    - `message: string`

      A human-readable explanation of why the dream failed.

  - `inputs: array of BetaDreamInput`

    The sources that the dream reads, from the request that created it.

    - `BetaDreamMemoryStoreInput object`

      The memory store that a dream reads, given as an entry in `inputs`.

      With `output_behavior` set to `update_existing`, the dream writes its result into this memory store. Otherwise the dream doesn't change it.

      - `type: "memory_store"`

      - `memory_store_id: string`

        The ID of the memory store for the dream to read (`memstore_...`).

        The memory store must be in the same workspace as the dream and must not be archived.

        minLength: 1

    - `BetaDreamSessionsInput object`

      The sessions that a dream reads, given as an entry in `inputs`.

      - `type: "sessions"`

      - `session_ids: array of string`

        The IDs of the sessions whose transcripts the dream reads (`sesn_...`).

        Give 1 to 100 IDs, with no duplicates. Each session must be in the same workspace as the dream. Responses list the IDs in sorted order.

  - `instructions: string or null`

    The guidance given when the dream was created, or `null` if none was given.

  - `model: BetaDreamModelConfig`

    The model that runs a dream, from the request that created it.

    The dream uses this model for all of its work. The response always gives the model as an object, even if the request gave only a model ID.

    - `id: string`

      The ID of the model that runs the dream, as given in the request that created it.

      minLength: 1, maxLength: 256

    - `speed: optional "standard" or "fast"`

      How fast the model generates output for the dream. Always `standard`.

      - `"standard"`

      - `"fast"`

  - `output_behavior: BetaOutputBehavior`

    Where the dream writes its result, as set in the request that created the dream. If that request left out `output_behavior`, the dream used the `create_new` behavior.

    - `BetaOutputBehaviorCreateNew object`

      Write the result to a new memory store that starts as a copy of the input memory store. This is the default.

      The new memory store is in the same workspace as the dream. The dream doesn't change the input memory store.

      - `type: "create_new"`

    - `BetaOutputBehaviorUpdateExisting object`

      Write the result into the input memory store instead of a new memory store.

      The credential must be allowed to write memory stores, or the request returns a 403 error. While another `update_existing` dream on the same memory store hasn't fully stopped, the request returns a 409 error.

      - `type: "update_existing"`

      - `memory_store_id: string`

        The ID of the memory store for the dream to write its result to (`memstore_...`). It must be the memory store in the `memory_store` entry of `inputs`.

        minLength: 1

  - `outputs: array of BetaDreamOutput`

    The memory store that holds the dream's result, as a one-item array, or an empty array until the dream records that memory store.

    The array is empty while the dream is `pending` and for a short time after it starts `running`. It can stay empty if the dream fails or is canceled before then. The memory store holds the complete result only once `status` is `completed`.

    See the [Dreams guide](https://platform.claude.com/docs/en/managed-agents/dreams?sdk=http#use-the-output) for how to review and use the result.

    - `type: "memory_store"`

    - `memory_store_id: string`

      The ID of the memory store that the dream writes its result to (`memstore_...`).

      With `output_behavior` set to `create_new`, this is a new memory store. With `update_existing`, it is the input memory store.

  - `session_id: string or null`

    The ID of the session that runs the dream (`sesn_...`), or `null` if that session hasn't started.

    Stream that session's events to follow what the dream reads and writes.

    See the [Dreams guide](https://platform.claude.com/docs/en/managed-agents/dreams?sdk=http#watch-the-pipeline-run) for how to watch a running dream.

  - `status: BetaDreamStatus`

    Where a dream is in its lifecycle.

    `completed`, `failed`, and `canceled` are final: once a dream has one of these statuses, its status doesn't change again.

    See the [Dreams guide](https://platform.claude.com/docs/en/managed-agents/dreams?sdk=http#lifecycle) for what each status means.

    - `"pending"`

      The dream is waiting to start and hasn't read its inputs yet.

      `outputs` is empty and every `usage` count is zero.

    - `"running"`

      The dream is reading its inputs and writing its result.

      `usage` updates while the dream has this status.

    - `"completed"`

      The dream finished and its output memory store holds the complete result.

    - `"failed"`

      The dream stopped with an error, which `error` describes.

      If `outputs` references a memory store, that memory store keeps what the dream wrote before it stopped.

    - `"canceled"`

      A cancel request stopped the dream before it reached `completed` or `failed`.

      If `outputs` references a memory store, that memory store keeps what the dream wrote. `usage` can keep changing after the cancel.

  - `usage: BetaDreamUsage`

    The dream's token counts, which stop changing once its `status` is `completed` or `failed`. After a cancel, they can keep changing.

    - `cache_creation_input_tokens: number`

      The dream's input tokens that were written to the prompt cache, for both the 5-minute and 1-hour cache durations.

      format: int32

    - `cache_read_input_tokens: number`

      The dream's input tokens that were read from the prompt cache.

      format: int32

    - `input_tokens: number`

      The dream's input tokens that weren't read from or written to the prompt cache.

      format: int32

    - `output_tokens: number`

      The tokens that the model generated for the dream.

      format: int32

## Example

```bash
curl https://api.anthropic.com/v1/dreams/$DREAM_ID/archive \
    -X POST \
    -H 'Content-Length: 0' \
    -H 'anthropic-version: 2026-10-21' \
    -H 'anthropic-beta: dreaming-2026-04-21' \
    -H "Authorization: Bearer $ANTHROPIC_API_KEY"
```

### Response (200)

```json
{
  "id": "id",
  "archived_at": "2019-12-27T18:11:19.117Z",
  "created_at": "2019-12-27T18:11:19.117Z",
  "ended_at": "2019-12-27T18:11:19.117Z",
  "error": {
    "message": "message",
    "type": "type"
  },
  "inputs": [
    {
      "memory_store_id": "x",
      "type": "memory_store"
    }
  ],
  "instructions": "instructions",
  "model": {
    "id": "x",
    "speed": "standard"
  },
  "output_behavior": {
    "type": "create_new"
  },
  "outputs": [
    {
      "memory_store_id": "memory_store_id",
      "type": "memory_store"
    }
  ],
  "session_id": "session_id",
  "status": "pending",
  "type": "dream",
  "usage": {
    "cache_creation_input_tokens": 0,
    "cache_read_input_tokens": 0,
    "input_tokens": 0,
    "output_tokens": 0
  }
}
```

## Example (Claude Platform on AWS)

```bash
curl https://aws-external-anthropic.$AWS_REGION.api.aws/v1/dreams/$DREAM_ID/archive \
    -X POST \
    -H 'anthropic-version: 2026-10-21' \
    -H 'anthropic-beta: dreaming-2026-04-21' \
    --aws-sigv4 "aws:amz:$AWS_REGION:aws-external-anthropic" \
    --user "$AWS_ACCESS_KEY_ID:$AWS_SECRET_ACCESS_KEY" \
    -H "x-amz-security-token: $AWS_SESSION_TOKEN" \
    -H "anthropic-workspace-id: $ANTHROPIC_AWS_WORKSPACE_ID"
```

## Example (Google Cloud, Anthropic managed)

```bash
curl https://claude.googleapis.com/v1/projects/$ANTHROPIC_GOOGLE_CLOUD_PROJECT/locations/global/workspaces/$ANTHROPIC_GOOGLE_CLOUD_WORKSPACE_ID/invoke/v1/dreams/$DREAM_ID/archive \
    -X POST \
    -H 'Content-Length: 0' \
    -H 'anthropic-version: 2026-10-21' \
    -H 'anthropic-beta: dreaming-2026-04-21' \
    -H "Authorization: Bearer $(gcloud auth application-default print-access-token)"
```