---
title: Archive a Memory Store (Amazon Bedrock)
url: https://platform.claude.com/docs/en/api/beta/bedrock/memory_stores/archive
---

# Archive a Memory Store (Amazon Bedrock)

**POST** `/anthropic/v1/memory_stores/{memory_store_id}/archive`

Archive a Memory Store

## Path parameters

- `memory_store_id: string`

  The ID of the memory store to archive (`memstore_...`). Archiving can't be undone. Archiving a store that is already archived returns it unchanged.

## Headers

- `"anthropic-version": optional string`

  The version of the Claude API you want to use.

  Read more about versioning and our version history [here](https://platform.claude.com/docs/en/api/versioning?sdk=http).

- `"anthropic-beta": optional array of AnthropicBeta`

  This endpoint is in beta: requests must send `managed-agents-2026-04-01` in this header.

  - `string`

  - `"computer-use-2024-10-22"`

  - `"computer-use-2025-01-24"`

  - `"output-128k-2025-02-19"`

  - `"mcp-client-2025-04-04"`

  - `"mcp-client-2025-11-20"`

  - `"dev-full-thinking-2025-05-14"`

  - `"interleaved-thinking-2025-05-14"`

  - `"code-execution-2025-05-22"`

  - `"context-1m-2025-08-07"`

  - `"context-management-2025-06-27"`

  - `"model-context-window-exceeded-2025-08-26"`

  - `"fast-mode-2026-02-01"`

  - `"output-300k-2026-03-24"`

  - `"user-profiles-2026-03-24"`

  - `"user-profiles-2026-08-18"`

  - `"user-profiles-2026-09-04"`

  - `"advisor-tool-2026-03-01"`

  - `"managed-agents-2026-04-01"`

  - `"dreaming-2026-04-21"`

  - `"thinking-token-count-2026-05-13"`

  - `"server-side-fallback-2026-06-01"`

  - `"server-side-fallback-2026-07-01"`

  - `"fallback-credit-2026-06-01"`

  - `"fallback-credit-2026-07-01"`

  - `"agent-memory-2026-07-22"`

  - `"mid-conversation-tool-changes-2026-07-01"`

  - `"compact-2026-01-12"`

  - `"computer-use-2025-11-24"`

  - `"mcp-tunnels-2026-06-22"`

  - `"structured-outputs-2025-11-13"`

  - `"task-budgets-2026-03-13"`

  - `"thinking-display-updates-2026-08-18"`

  - `"mid-conversation-output-config-2026-07-01"`

  - `"thinking-binding-controls-2026-08-01"`

  - `"mid-conversation-system-clear-at-2026-08-21"`

  - `"compact-2026-09-04"`

  - `"inline-tools-2026-09-15"`

  - `"mcp-client-2026-09-15"`

  - `"ce-plugins-2026-09-01"`

  - `"spend-limit-reads-2026-09-26"`

  - `"telemetry-destinations-2026-08-11"`

  - `"webhooks-2026-10-07"`

  - `"admin-user-sign-out-2026-10-08"`

  - `"message-threads-2026-08-12"`

  - `"analytics-usage-cost-2026-08-24"`

  - `"experimental-claude-tag-2026-10-21"`

  - `"admin-ip-allowlist-2026-10-22"`

  - `"ce-claude-code-managed-settings-2026-10-06"`

  - `"ce-connectors-2026-09-16"`

  - `"ce-project-tags-2026-10-09"`

  - `"efs-2026-10-01"`

  - `"google-managed-data-controls-2026-09-01"`

  - `"mcp-client-2026-11-21"`

  - `"platform-efs-attestation-2026-11-05"`

  - `"resumption-2026-10-08"`

  - `"thinking-display-titles-2026-12-01"`

  - `"user-profiles-billing-2026-10-01"`

## Returns

- `BetaManagedAgentsBedrockMemoryStore object`

  A `memory_store` on Amazon Bedrock: a named container for agent memories. Attach a store to a session via `resources[]`.

  - `type: "memory_store"`

  - `id: string`

    The unique ID of the memory store (`memstore_...`). Use it to attach the store to a session.

    pattern: ^memstore_(local_)?[0-9A-Za-z]{24}$

  - `archived_at: string or null`

    When the memory store was archived. Null if it hasn't been.

    format: date-time

  - `backend: BetaManagedAgentsMemoryStoreBackend`

    Where the store's memories are kept. It never changes.

    - `BetaManagedAgentsManagedMemoryStoreBackend object`

      The service manages the memories. You supply no S3 bucket, and nothing is mounted in the sandbox.

      - `type: "managed"`

  - `created_at: string`

    When the memory store was created.

    format: date-time

  - `created_by: BetaManagedAgentsCallerIdentity or null`

    The caller that created the memory store. Null when no creator was recorded.

    - `BetaManagedAgentsPersonActor object`

      A person who signed in through an identity provider.

      - `type: "person_actor"`

      - `issuer: string`

        The person's identity provider.

        maxLength: 512

      - `subject: string`

        The person's subject at that identity provider.

        maxLength: 1024

    - `BetaManagedAgentsRoleActor object`

      An IAM role.

      - `type: "role_actor"`

      - `arn: string`

        The IAM role's ARN.

        maxLength: 768

      - `role_id: string`

        The IAM role's unique ID.

        maxLength: 128

    - `BetaManagedAgentsIAMUserActor object`

      An IAM user.

      - `type: "iam_user_actor"`

      - `arn: string`

        The IAM user's ARN at the time of the request. Renaming the user changes its ARN and not its ID.

        maxLength: 768

      - `iam_user_id: string`

        The IAM user's unique ID.

        maxLength: 128

    - `BetaManagedAgentsRootUserActor object`

      The root user of an AWS account.

      - `type: "root_user_actor"`

      - `arn: string`

        The root user's ARN.

        maxLength: 768

  - `description: string`

    Free-text description of what the store contains. Empty string when unset.

  - `metadata: map[string]`

    Key-value pairs for your own use.

  - `name: string`

    Human-readable name for the store.

  - `resource_arn: string or null`

    ARN of the memory store itself, not of an IAM role. It never changes. Null for a store that was created without one.

    maxLength: 512

  - `updated_at: string`

    When the memory store was last changed. Archiving the store sets it too, the first time only.

    format: date-time

## Example

```bash
curl https://bedrock.$AWS_REGION.amazonaws.com/anthropic/v1/memory_stores/$MEMORY_STORE_ID/archive \
    -X POST \
    -H 'anthropic-version: 2026-10-21' \
    -H 'anthropic-beta: managed-agents-2026-04-01' \
    --aws-sigv4 "aws:amz:$AWS_REGION:bedrock" \
    --user "$AWS_ACCESS_KEY_ID:$AWS_SECRET_ACCESS_KEY" \
    -H "x-amz-security-token: $AWS_SESSION_TOKEN"
```

### Response (200)

```json
{
  "id": "memstore_01Wf3kQ8tZxB2mVr7HcJ4aNd",
  "archived_at": null,
  "backend": {
    "type": "managed"
  },
  "created_at": "2026-03-15T10:00:00Z",
  "created_by": {
    "arn": "arn:aws:iam::111122223333:role/ExampleRole",
    "role_id": "AROAEXAMPLEID",
    "type": "role_actor"
  },
  "description": "Per-user preferences and project context.",
  "metadata": {},
  "name": "User Preferences",
  "resource_arn": null,
  "type": "memory_store",
  "updated_at": "2026-03-15T10:00:00Z"
}
```