---
title: Archive a Memory Store
url: https://platform.claude.com/docs/en/api/beta/memory_stores/archive
---

# Archive a Memory Store

See the [Amazon Bedrock version](/docs/en/api/http/beta/bedrock/memory_stores/archive.md) of this page.

**POST** `/v1/memory_stores/{memory_store_id}/archive`

Archive a Memory Store

## Path parameters

- `memory_store_id: string`

  The ID of the memory store to archive (`memstore_...`).

  Archiving can't be undone. Archiving a store that is already archived returns it unchanged.

## Headers

- `"anthropic-version": optional string`

  The version of the Claude API you want to use.

  Read more about versioning and our version history [here](https://platform.claude.com/docs/en/api/versioning?sdk=http).

- `"anthropic-beta": optional array of AnthropicBeta`

  This endpoint is in beta: requests must send `agent-memory-2026-07-22` or `managed-agents-2026-04-01` in this header.

  - `string`

  - `"computer-use-2024-10-22"`

  - `"computer-use-2025-01-24"`

  - `"output-128k-2025-02-19"`

  - `"mcp-client-2025-04-04"`

  - `"mcp-client-2025-11-20"`

  - `"dev-full-thinking-2025-05-14"`

  - `"interleaved-thinking-2025-05-14"`

  - `"code-execution-2025-05-22"`

  - `"context-1m-2025-08-07"`

  - `"context-management-2025-06-27"`

  - `"model-context-window-exceeded-2025-08-26"`

  - `"fast-mode-2026-02-01"`

  - `"output-300k-2026-03-24"`

  - `"user-profiles-2026-03-24"`

  - `"user-profiles-2026-08-18"`

  - `"user-profiles-2026-09-04"`

  - `"advisor-tool-2026-03-01"`

  - `"managed-agents-2026-04-01"`

  - `"dreaming-2026-04-21"`

  - `"thinking-token-count-2026-05-13"`

  - `"server-side-fallback-2026-06-01"`

  - `"server-side-fallback-2026-07-01"`

  - `"fallback-credit-2026-06-01"`

  - `"fallback-credit-2026-07-01"`

  - `"agent-memory-2026-07-22"`

  - `"mid-conversation-tool-changes-2026-07-01"`

  - `"compact-2026-01-12"`

  - `"computer-use-2025-11-24"`

  - `"mcp-tunnels-2026-06-22"`

  - `"structured-outputs-2025-11-13"`

  - `"task-budgets-2026-03-13"`

  - `"thinking-display-updates-2026-08-18"`

  - `"mid-conversation-output-config-2026-07-01"`

  - `"thinking-binding-controls-2026-08-01"`

  - `"mid-conversation-system-clear-at-2026-08-21"`

  - `"compact-2026-09-04"`

  - `"inline-tools-2026-09-15"`

  - `"mcp-client-2026-09-15"`

  - `"ce-plugins-2026-09-01"`

  - `"spend-limit-reads-2026-09-26"`

  - `"telemetry-destinations-2026-08-11"`

  - `"webhooks-2026-10-07"`

  - `"admin-user-sign-out-2026-10-08"`

  - `"message-threads-2026-08-12"`

  - `"analytics-usage-cost-2026-08-24"`

  - `"experimental-claude-tag-2026-10-21"`

  - `"admin-ip-allowlist-2026-10-22"`

  - `"ce-claude-code-managed-settings-2026-10-06"`

  - `"ce-connectors-2026-09-16"`

  - `"ce-project-tags-2026-10-09"`

  - `"efs-2026-10-01"`

  - `"google-managed-data-controls-2026-09-01"`

  - `"mcp-client-2026-11-21"`

  - `"platform-efs-attestation-2026-11-05"`

  - `"resumption-2026-10-08"`

  - `"thinking-display-titles-2026-12-01"`

  - `"user-profiles-billing-2026-10-01"`

- `"anthropic-workspace-id": optional string`

  Optional header to select the Workspace for this request. The value is a Workspace ID (for example, `wrkspc_011CZkZaBF1tNoB5wlCeusgy`).

  Only needed for credentials that can act on more than one Workspace. A credential that belongs to a specific Workspace may omit it; if sent, it must match that Workspace.

## Returns

- `BetaManagedAgentsMemoryStore object`

  A `memory_store`: a named container for agent memories, scoped to a workspace. Attach a store to a session via `resources[]` to mount it as a directory the agent can read and write.

  - `type: "memory_store"`

  - `id: string`

    The unique ID of the memory store (`memstore_...`). Use it to attach the store to a session.

  - `archived_at: string or null`

    When the memory store was archived, in RFC 3339, or `null` if it hasn't been.

    Archiving can't be undone. An archived store can't be attached to new sessions. You can't create or update its memories or update the store. You can still read and delete its memories, redact their versions, and delete the store.

    See the [memory guide](https://platform.claude.com/docs/en/managed-agents/memory?sdk=http#archive-a-store) to learn more about archiving.

    format: date-time

  - `created_at: string`

    When the memory store was created, in RFC 3339.

    format: date-time

  - `description: string`

    Free-text description of what the store contains, up to 1,024 characters. Included in the agent's system prompt when the store is attached, so word it to be useful to the agent. Empty string when unset.

  - `metadata: map[string]`

    Key-value pairs for your own use, such as the end user that the store belongs to.

    A store has at most 16 pairs. Keys are 1 to 64 characters long and values at most 512 characters. You can't filter lists by metadata.

  - `name: string`

    Human-readable name for the store. 1–255 characters. The store's mount-path slug under `/mnt/memory/` is derived from this name.

  - `updated_at: string`

    When the memory store was last changed, in RFC 3339.

    Changing its `name`, `description`, or `metadata` updates it. Archiving the store does too. Changes to the store's memories don't.

    format: date-time

## Example

```bash
curl https://api.anthropic.com/v1/memory_stores/$MEMORY_STORE_ID/archive \
    -X POST \
    -H 'Content-Length: 0' \
    -H 'anthropic-version: 2026-10-21' \
    -H 'anthropic-beta: agent-memory-2026-07-22' \
    -H "Authorization: Bearer $ANTHROPIC_API_KEY"
```

### Response (200)

```json
{
  "id": "id",
  "archived_at": "2019-12-27T18:11:19.117Z",
  "created_at": "2019-12-27T18:11:19.117Z",
  "description": "description",
  "metadata": {
    "foo": "string"
  },
  "name": "name",
  "type": "memory_store",
  "updated_at": "2019-12-27T18:11:19.117Z"
}
```

## Example (Claude Platform on AWS)

```bash
curl https://aws-external-anthropic.$AWS_REGION.api.aws/v1/memory_stores/$MEMORY_STORE_ID/archive \
    -X POST \
    -H 'anthropic-version: 2026-10-21' \
    -H 'anthropic-beta: agent-memory-2026-07-22' \
    --aws-sigv4 "aws:amz:$AWS_REGION:aws-external-anthropic" \
    --user "$AWS_ACCESS_KEY_ID:$AWS_SECRET_ACCESS_KEY" \
    -H "x-amz-security-token: $AWS_SESSION_TOKEN" \
    -H "anthropic-workspace-id: $ANTHROPIC_AWS_WORKSPACE_ID"
```

## Example (Google Cloud, Anthropic managed)

```bash
curl https://claude.googleapis.com/v1/projects/$ANTHROPIC_GOOGLE_CLOUD_PROJECT/locations/global/workspaces/$ANTHROPIC_GOOGLE_CLOUD_WORKSPACE_ID/invoke/v1/memory_stores/$MEMORY_STORE_ID/archive \
    -X POST \
    -H 'Content-Length: 0' \
    -H 'anthropic-version: 2026-10-21' \
    -H 'anthropic-beta: agent-memory-2026-07-22' \
    -H "Authorization: Bearer $(gcloud auth application-default print-access-token)"
```