---
title: Archive a Vault
url: https://platform.claude.com/docs/en/api/beta/vaults/archive
---

# Archive a Vault

**POST** `/v1/vaults/{vault_id}/archive`

Archive a Vault

## Path parameters

- `vault_id: string`

  Unique identifier of the vault to archive.

## Headers

- `"anthropic-version": optional string`

  The version of the Claude API you want to use.

  Read more about versioning and our version history [here](https://platform.claude.com/docs/en/api/versioning?sdk=http).

- `"anthropic-beta": optional array of AnthropicBeta`

  This endpoint is in beta: requests must send `managed-agents-2026-04-01` in this header.

  - `string`

  - `"computer-use-2024-10-22"`

  - `"computer-use-2025-01-24"`

  - `"output-128k-2025-02-19"`

  - `"mcp-client-2025-04-04"`

  - `"mcp-client-2025-11-20"`

  - `"dev-full-thinking-2025-05-14"`

  - `"interleaved-thinking-2025-05-14"`

  - `"code-execution-2025-05-22"`

  - `"context-1m-2025-08-07"`

  - `"context-management-2025-06-27"`

  - `"model-context-window-exceeded-2025-08-26"`

  - `"fast-mode-2026-02-01"`

  - `"output-300k-2026-03-24"`

  - `"user-profiles-2026-03-24"`

  - `"user-profiles-2026-08-18"`

  - `"user-profiles-2026-09-04"`

  - `"advisor-tool-2026-03-01"`

  - `"managed-agents-2026-04-01"`

  - `"dreaming-2026-04-21"`

  - `"thinking-token-count-2026-05-13"`

  - `"server-side-fallback-2026-06-01"`

  - `"server-side-fallback-2026-07-01"`

  - `"fallback-credit-2026-06-01"`

  - `"fallback-credit-2026-07-01"`

  - `"agent-memory-2026-07-22"`

  - `"mid-conversation-tool-changes-2026-07-01"`

  - `"compact-2026-01-12"`

  - `"computer-use-2025-11-24"`

  - `"mcp-tunnels-2026-06-22"`

  - `"structured-outputs-2025-11-13"`

  - `"task-budgets-2026-03-13"`

  - `"thinking-display-updates-2026-08-18"`

  - `"mid-conversation-output-config-2026-07-01"`

  - `"thinking-binding-controls-2026-08-01"`

  - `"mid-conversation-system-clear-at-2026-08-21"`

  - `"compact-2026-09-04"`

  - `"inline-tools-2026-09-15"`

  - `"mcp-client-2026-09-15"`

  - `"ce-plugins-2026-09-01"`

  - `"spend-limit-reads-2026-09-26"`

  - `"telemetry-destinations-2026-08-11"`

  - `"webhooks-2026-10-07"`

  - `"admin-user-sign-out-2026-10-08"`

  - `"message-threads-2026-08-12"`

  - `"analytics-usage-cost-2026-08-24"`

  - `"experimental-claude-tag-2026-10-21"`

  - `"admin-ip-allowlist-2026-10-22"`

  - `"ce-claude-code-managed-settings-2026-10-06"`

  - `"ce-connectors-2026-09-16"`

  - `"ce-project-tags-2026-10-09"`

  - `"efs-2026-10-01"`

  - `"google-managed-data-controls-2026-09-01"`

  - `"mcp-client-2026-11-21"`

  - `"platform-efs-attestation-2026-11-05"`

  - `"resumption-2026-10-08"`

  - `"thinking-display-titles-2026-12-01"`

  - `"user-profiles-billing-2026-10-01"`

- `"anthropic-workspace-id": optional string`

  Optional header to select the Workspace for this request. The value is a Workspace ID (for example, `wrkspc_011CZkZaBF1tNoB5wlCeusgy`).

  Only needed for credentials that can act on more than one Workspace. A credential that belongs to a specific Workspace may omit it; if sent, it must match that Workspace.

## Returns

- `BetaManagedAgentsVault object`

  A vault that stores credentials for use by agents during sessions.

  - `type: "vault"`

  - `id: string`

    The unique ID of the vault (`vlt_...`).

  - `archived_at: string or null`

    When the vault was archived. Null if not archived.

    format: date-time

  - `created_at: string`

    A timestamp in RFC 3339 format

    format: date-time

  - `display_name: string`

    Human-readable name for the vault.

  - `metadata: map[string]`

    Arbitrary key-value metadata attached to the vault.

  - `updated_at: string`

    A timestamp in RFC 3339 format

    format: date-time

## Example

```bash
curl https://api.anthropic.com/v1/vaults/$VAULT_ID/archive \
    -X POST \
    -H 'Content-Length: 0' \
    -H 'anthropic-version: 2026-10-21' \
    -H 'anthropic-beta: managed-agents-2026-04-01' \
    -H "Authorization: Bearer $ANTHROPIC_API_KEY"
```

### Response (200)

```json
{
  "id": "vlt_011CZkZDLs7fYzm1hXNPeRjv",
  "archived_at": null,
  "created_at": "2026-03-15T10:00:00Z",
  "display_name": "Example vault",
  "metadata": {
    "environment": "production"
  },
  "type": "vault",
  "updated_at": "2026-03-15T10:00:00Z"
}
```

## Example (Claude Platform on AWS)

```bash
curl https://aws-external-anthropic.$AWS_REGION.api.aws/v1/vaults/$VAULT_ID/archive \
    -X POST \
    -H 'anthropic-version: 2026-10-21' \
    -H 'anthropic-beta: managed-agents-2026-04-01' \
    --aws-sigv4 "aws:amz:$AWS_REGION:aws-external-anthropic" \
    --user "$AWS_ACCESS_KEY_ID:$AWS_SECRET_ACCESS_KEY" \
    -H "x-amz-security-token: $AWS_SESSION_TOKEN" \
    -H "anthropic-workspace-id: $ANTHROPIC_AWS_WORKSPACE_ID"
```

## Example (Google Cloud, Anthropic managed)

```bash
curl https://claude.googleapis.com/v1/projects/$ANTHROPIC_GOOGLE_CLOUD_PROJECT/locations/global/workspaces/$ANTHROPIC_GOOGLE_CLOUD_WORKSPACE_ID/invoke/v1/vaults/$VAULT_ID/archive \
    -X POST \
    -H 'Content-Length: 0' \
    -H 'anthropic-version: 2026-10-21' \
    -H 'anthropic-beta: managed-agents-2026-04-01' \
    -H "Authorization: Bearer $(gcloud auth application-default print-access-token)"
```