---
title: Archive Agent (Amazon Bedrock)
url: https://platform.claude.com/docs/en/api/beta/bedrock/agents/archive
---

# Archive Agent (Amazon Bedrock)

**POST** `/anthropic/v1/agents/{agent_id}/archive`

Archive Agent

## Path parameters

- `agent_id: string`

  Unique identifier of the agent to archive.

## Headers

- `"anthropic-version": optional string`

  The version of the Claude API you want to use.

  Read more about versioning and our version history [here](https://platform.claude.com/docs/en/api/versioning?sdk=http).

- `"anthropic-beta": optional array of AnthropicBeta`

  This endpoint is in beta: requests must send `managed-agents-2026-04-01` in this header.

  - `string`

  - `"computer-use-2024-10-22"`

  - `"computer-use-2025-01-24"`

  - `"output-128k-2025-02-19"`

  - `"mcp-client-2025-04-04"`

  - `"mcp-client-2025-11-20"`

  - `"dev-full-thinking-2025-05-14"`

  - `"interleaved-thinking-2025-05-14"`

  - `"code-execution-2025-05-22"`

  - `"context-1m-2025-08-07"`

  - `"context-management-2025-06-27"`

  - `"model-context-window-exceeded-2025-08-26"`

  - `"fast-mode-2026-02-01"`

  - `"output-300k-2026-03-24"`

  - `"user-profiles-2026-03-24"`

  - `"user-profiles-2026-08-18"`

  - `"user-profiles-2026-09-04"`

  - `"advisor-tool-2026-03-01"`

  - `"managed-agents-2026-04-01"`

  - `"dreaming-2026-04-21"`

  - `"thinking-token-count-2026-05-13"`

  - `"server-side-fallback-2026-06-01"`

  - `"server-side-fallback-2026-07-01"`

  - `"fallback-credit-2026-06-01"`

  - `"fallback-credit-2026-07-01"`

  - `"agent-memory-2026-07-22"`

  - `"mid-conversation-tool-changes-2026-07-01"`

  - `"compact-2026-01-12"`

  - `"computer-use-2025-11-24"`

  - `"mcp-tunnels-2026-06-22"`

  - `"structured-outputs-2025-11-13"`

  - `"task-budgets-2026-03-13"`

  - `"thinking-display-updates-2026-08-18"`

  - `"mid-conversation-output-config-2026-07-01"`

  - `"thinking-binding-controls-2026-08-01"`

  - `"mid-conversation-system-clear-at-2026-08-21"`

  - `"compact-2026-09-04"`

  - `"inline-tools-2026-09-15"`

  - `"mcp-client-2026-09-15"`

  - `"ce-plugins-2026-09-01"`

  - `"spend-limit-reads-2026-09-26"`

  - `"telemetry-destinations-2026-08-11"`

  - `"webhooks-2026-10-07"`

  - `"admin-user-sign-out-2026-10-08"`

  - `"message-threads-2026-08-12"`

  - `"analytics-usage-cost-2026-08-24"`

  - `"experimental-claude-tag-2026-10-21"`

  - `"admin-ip-allowlist-2026-10-22"`

  - `"ce-claude-code-managed-settings-2026-10-06"`

  - `"ce-connectors-2026-09-16"`

  - `"ce-project-tags-2026-10-09"`

  - `"efs-2026-10-01"`

  - `"google-managed-data-controls-2026-09-01"`

  - `"mcp-client-2026-11-21"`

  - `"platform-efs-attestation-2026-11-05"`

  - `"resumption-2026-10-08"`

  - `"thinking-display-titles-2026-12-01"`

  - `"user-profiles-billing-2026-10-01"`

## Returns

- `BetaManagedAgentsBedrockAgent object`

  A Managed Agents `agent` on Amazon Bedrock.

  - `type: "agent"`

  - `id: string`

    Unique identifier of the agent.

    pattern: ^agent_(local_)?01[1-9A-HJ-NP-Za-km-z]{22}$

  - `archived_at: string or null`

    When the agent was archived. Null if not archived.

    format: date-time

  - `created_at: string`

    When version 1 was created. The same on every version.

    format: date-time

  - `created_by: BetaManagedAgentsCallerIdentity or null`

    The caller that created the agent. The same on every version. Null when no creator was recorded.

    - `BetaManagedAgentsPersonActor object`

      A person who signed in through an identity provider.

      - `type: "person_actor"`

      - `issuer: string`

        The person's identity provider.

        maxLength: 512

      - `subject: string`

        The person's subject at that identity provider.

        maxLength: 1024

    - `BetaManagedAgentsRoleActor object`

      An IAM role.

      - `type: "role_actor"`

      - `arn: string`

        The IAM role's ARN.

        maxLength: 768

      - `role_id: string`

        The IAM role's unique ID.

        maxLength: 128

    - `BetaManagedAgentsIAMUserActor object`

      An IAM user.

      - `type: "iam_user_actor"`

      - `arn: string`

        The IAM user's ARN at the time of the request. Renaming the user changes its ARN and not its ID.

        maxLength: 768

      - `iam_user_id: string`

        The IAM user's unique ID.

        maxLength: 128

    - `BetaManagedAgentsRootUserActor object`

      The root user of an AWS account.

      - `type: "root_user_actor"`

      - `arn: string`

        The root user's ARN.

        maxLength: 768

  - `description: string or null`

    Description of what the agent does. Null until set.

  - `mcp_servers: array of BetaManagedAgentsGatewayMCPServer`

    MCP servers the agent connects to.

    - `BetaManagedAgentsAWSAgentCoreGatewayMCPServer object`

      MCP server connection through an Amazon Bedrock AgentCore gateway as returned in API responses.

      - `type: "aws_agentcore_gateway"`

      - `gateway_arn: string`

        ARN of the gateway.

      - `name: string`

        Unique name of this server, referenced by mcp_toolset configurations.

  - `metadata: map[string]`

    Arbitrary key-value metadata.

  - `model: BetaManagedAgentsModelConfig`

    Model the agent uses.

    - `id: BetaManagedAgentsModel`

      The model that will power your agent.

      See [models](https://docs.anthropic.com/en/docs/models-overview) for additional details and options.

      - `"claude-opus-5-6"`

        Powerful intelligence for coding, knowledge work, and long-running agents

      - `"claude-sonnet-5-6"`

        Efficient model for coding and agents

      - `"claude-fable-5-2"`

        Built for the most ambitious work in coding, enterprise workflows, and the sciences

      - `"claude-haiku-5-5"`

        Fastest model for high-volume, real-time tasks

      - `"claude-sonnet-5-5"`

        Efficient model for coding and agents

      - `"claude-opus-5-5"`

        Powerful intelligence for coding, knowledge work, and long-running agents

      - `"claude-fable-5-1"`

        Frontier intelligence for ambitious tasks across coding, scientific discovery, and enterprise workflows

      - `"claude-sonnet-5"`

        Efficient model for coding and agents

      - `"claude-fable-5"`

        Next generation of intelligence for the hardest knowledge work and coding problems

      - `"claude-opus-5"`

        Powerful intelligence for long-running agents and coding

      - `"claude-opus-4-8"`

        Powerful intelligence for long-running agents and coding

      - `"claude-opus-4-7"`

        Powerful intelligence for long-running agents and coding

      - `"claude-opus-4-6"`

        Powerful intelligence for long-running agents and coding

      - `"claude-sonnet-4-6"`

        Best combination of speed and intelligence

      - `"claude-haiku-4-5"`

      - `"claude-haiku-4-5-20251001"`

      - `"claude-opus-4-5"`

        **Deprecated**: Will reach end-of-life on January 22, 2027. Please migrate to claude-opus-5-5. Visit https://docs.anthropic.com/en/docs/resources/model-deprecations for more information.

        Powerful intelligence for long-running agents and coding

      - `"claude-opus-4-5-20251101"`

        **Deprecated**: Will reach end-of-life on January 22, 2027. Please migrate to claude-opus-5-5. Visit https://docs.anthropic.com/en/docs/resources/model-deprecations for more information.

        Powerful intelligence for long-running agents and coding

      - `string`

    - `effort: optional BetaManagedAgentsEffortLow or BetaManagedAgentsEffortMedium or BetaManagedAgentsEffortHigh or 2 more`

      How hard Claude works on each inference call. One of `low`, `medium`, `high`, `xhigh`, `max`. Always present; resolved to the per-model default at save time when not supplied.

      - `BetaManagedAgentsEffortLow object`

        Low effort. Favors latency over reasoning depth.

        - `type: "low"`

      - `BetaManagedAgentsEffortMedium object`

        Medium effort. Balances latency and reasoning depth.

        - `type: "medium"`

      - `BetaManagedAgentsEffortHigh object`

        High effort. Favors reasoning depth.

        - `type: "high"`

      - `BetaManagedAgentsEffortXHigh object`

        Extra-high effort. Not all models accept this level.

        - `type: "xhigh"`

      - `BetaManagedAgentsEffortMax object`

        Maximum effort. Favors reasoning depth over latency.

        - `type: "max"`

    - `inference_geo: optional string`

      Geographic region for model inference. When unset, requests fall through to the workspace's default_inference_geo.

    - `speed: optional "standard" or "fast"`

      Inference speed mode. `fast` provides significantly faster output token generation at premium pricing. Defaults to `standard`. Not all models support `fast`; invalid combinations are rejected at create time.

      - `"standard"`

      - `"fast"`

  - `multiagent: BetaManagedAgentsBedrockMultiagent or null`

    Multiagent orchestration configuration. Null when the agent is single-threaded.

    - `BetaManagedAgentsBedrockMultiagentCoordinator object`

      Resolved coordinator topology with a concrete agent roster.

      - `type: "coordinator"`

      - `agents: array of BetaManagedAgentsBedrockMultiagentRosterEntry`

        Agents the coordinator may spawn as session threads, each resolved to a specific version.

        - `BetaManagedAgentsAgentReference object`

          A resolved agent reference with a concrete version.

          - `type: "agent"`

          - `id: string`

          - `version: number`

            format: int32

  - `name: string`

    Human-readable name of the agent.

  - `resource_arn: string or null`

    ARN of the agent itself, not of an IAM role. It never changes. Null for an agent that was created without one.

    maxLength: 512

  - `skills: array of BetaManagedAgentsSandboxSkill`

    Folders of skills available to the agent.

    - `BetaManagedAgentsSandboxPathSkill object`

      A folder in the session's sandbox that contains skills, as returned in API responses.

      - `type: "sandbox_path"`

      - `path: string`

        Absolute path of the folder.

    - `BetaManagedAgentsS3MountSkill object`

      An S3 folder that contains skills, as returned in API responses.

      - `type: "s3_mount"`

      - `mount_path: string`

        Where the folder is mounted in the sandbox.

      - `region: string`

        AWS Region of the bucket.

      - `s3_uri: string`

        The S3 folder, with exactly one trailing `/`. `{session_id}` is returned as written.

  - `system: string or null`

    System prompt. Null until set.

  - `tools: array of BetaManagedAgentsBedrockAgentTool`

    Tool configurations available to the agent, with every default filled in.

    - `BetaManagedAgentsAgentToolset20260401 object`

      - `type: "agent_toolset_20260401"`

      - `configs: array of BetaManagedAgentsAgentToolConfig`

        - `BetaManagedAgentsBashToolConfig object`

          Configuration for the bash tool.

          - `type: "bash"`

          - `enabled: boolean`

          - `name: "bash"`

          - `permission_policy: BetaManagedAgentsAlwaysAllowPolicy or BetaManagedAgentsAlwaysAskPolicy or BetaManagedAgentsAutoPolicy`

            Permission policy for tool execution.

            - `BetaManagedAgentsAlwaysAllowPolicy object`

              Tool calls are automatically approved without user confirmation.

              - `type: "always_allow"`

            - `BetaManagedAgentsAlwaysAskPolicy object`

              Tool calls require user confirmation before execution.

              - `type: "always_ask"`

            - `BetaManagedAgentsAutoPolicy object`

              The server decides each tool call individually: it judges, from the tool, its input, and the session content so far, whether the call is safe to execute or high-risk, and evaluates it to allow when judged safe and to deny when judged high-risk. A call the server cannot reach a judgement on evaluates to ask, or for some causes to deny, for example when the organization is out of credits or has reached a spend limit.

              - `type: "auto"`

        - `BetaManagedAgentsEditToolConfig object`

          Configuration for the edit tool.

          - `type: "edit"`

          - `enabled: boolean`

          - `name: "edit"`

          - `permission_policy: BetaManagedAgentsAlwaysAllowPolicy or BetaManagedAgentsAlwaysAskPolicy or BetaManagedAgentsAutoPolicy`

            Permission policy for tool execution.

            - `BetaManagedAgentsAlwaysAllowPolicy object`

              Tool calls are automatically approved without user confirmation.

            - `BetaManagedAgentsAlwaysAskPolicy object`

              Tool calls require user confirmation before execution.

            - `BetaManagedAgentsAutoPolicy object`

              The server decides each tool call individually: it judges, from the tool, its input, and the session content so far, whether the call is safe to execute or high-risk, and evaluates it to allow when judged safe and to deny when judged high-risk. A call the server cannot reach a judgement on evaluates to ask, or for some causes to deny, for example when the organization is out of credits or has reached a spend limit.

        - `BetaManagedAgentsReadToolConfig object`

          Configuration for the read tool.

          - `type: "read"`

          - `enabled: boolean`

          - `name: "read"`

          - `permission_policy: BetaManagedAgentsAlwaysAllowPolicy or BetaManagedAgentsAlwaysAskPolicy or BetaManagedAgentsAutoPolicy`

            Permission policy for tool execution.

            - `BetaManagedAgentsAlwaysAllowPolicy object`

              Tool calls are automatically approved without user confirmation.

            - `BetaManagedAgentsAlwaysAskPolicy object`

              Tool calls require user confirmation before execution.

            - `BetaManagedAgentsAutoPolicy object`

              The server decides each tool call individually: it judges, from the tool, its input, and the session content so far, whether the call is safe to execute or high-risk, and evaluates it to allow when judged safe and to deny when judged high-risk. A call the server cannot reach a judgement on evaluates to ask, or for some causes to deny, for example when the organization is out of credits or has reached a spend limit.

        - `BetaManagedAgentsWriteToolConfig object`

          Configuration for the write tool.

          - `type: "write"`

          - `enabled: boolean`

          - `name: "write"`

          - `permission_policy: BetaManagedAgentsAlwaysAllowPolicy or BetaManagedAgentsAlwaysAskPolicy or BetaManagedAgentsAutoPolicy`

            Permission policy for tool execution.

            - `BetaManagedAgentsAlwaysAllowPolicy object`

              Tool calls are automatically approved without user confirmation.

            - `BetaManagedAgentsAlwaysAskPolicy object`

              Tool calls require user confirmation before execution.

            - `BetaManagedAgentsAutoPolicy object`

              The server decides each tool call individually: it judges, from the tool, its input, and the session content so far, whether the call is safe to execute or high-risk, and evaluates it to allow when judged safe and to deny when judged high-risk. A call the server cannot reach a judgement on evaluates to ask, or for some causes to deny, for example when the organization is out of credits or has reached a spend limit.

        - `BetaManagedAgentsGlobToolConfig object`

          Configuration for the glob tool.

          - `type: "glob"`

          - `enabled: boolean`

          - `name: "glob"`

          - `permission_policy: BetaManagedAgentsAlwaysAllowPolicy or BetaManagedAgentsAlwaysAskPolicy or BetaManagedAgentsAutoPolicy`

            Permission policy for tool execution.

            - `BetaManagedAgentsAlwaysAllowPolicy object`

              Tool calls are automatically approved without user confirmation.

            - `BetaManagedAgentsAlwaysAskPolicy object`

              Tool calls require user confirmation before execution.

            - `BetaManagedAgentsAutoPolicy object`

              The server decides each tool call individually: it judges, from the tool, its input, and the session content so far, whether the call is safe to execute or high-risk, and evaluates it to allow when judged safe and to deny when judged high-risk. A call the server cannot reach a judgement on evaluates to ask, or for some causes to deny, for example when the organization is out of credits or has reached a spend limit.

        - `BetaManagedAgentsGrepToolConfig object`

          Configuration for the grep tool.

          - `type: "grep"`

          - `enabled: boolean`

          - `name: "grep"`

          - `permission_policy: BetaManagedAgentsAlwaysAllowPolicy or BetaManagedAgentsAlwaysAskPolicy or BetaManagedAgentsAutoPolicy`

            Permission policy for tool execution.

            - `BetaManagedAgentsAlwaysAllowPolicy object`

              Tool calls are automatically approved without user confirmation.

            - `BetaManagedAgentsAlwaysAskPolicy object`

              Tool calls require user confirmation before execution.

            - `BetaManagedAgentsAutoPolicy object`

              The server decides each tool call individually: it judges, from the tool, its input, and the session content so far, whether the call is safe to execute or high-risk, and evaluates it to allow when judged safe and to deny when judged high-risk. A call the server cannot reach a judgement on evaluates to ask, or for some causes to deny, for example when the organization is out of credits or has reached a spend limit.

        - `BetaManagedAgentsWebFetchToolConfig object`

          Configuration for the web_fetch tool.

          - `type: "web_fetch"`

          - `enabled: boolean`

          - `name: "web_fetch"`

          - `permission_policy: BetaManagedAgentsAlwaysAllowPolicy or BetaManagedAgentsAlwaysAskPolicy or BetaManagedAgentsAutoPolicy`

            Permission policy for tool execution.

            - `BetaManagedAgentsAlwaysAllowPolicy object`

              Tool calls are automatically approved without user confirmation.

            - `BetaManagedAgentsAlwaysAskPolicy object`

              Tool calls require user confirmation before execution.

            - `BetaManagedAgentsAutoPolicy object`

              The server decides each tool call individually: it judges, from the tool, its input, and the session content so far, whether the call is safe to execute or high-risk, and evaluates it to allow when judged safe and to deny when judged high-risk. A call the server cannot reach a judgement on evaluates to ask, or for some causes to deny, for example when the organization is out of credits or has reached a spend limit.

          - `url_sources: BetaManagedAgentsWebFetchURLSources or null`

            Which sources contribute URLs the tool may fetch, always in the object form. Null when not set, which allows every source.

            - `client_tool_results: BetaManagedAgentsWebFetchURLSourceToolFilter or null`

              Which custom tools' results contribute URLs that may be fetched. Null when not set, which allows every custom tool's results.

              - `BetaManagedAgentsWebFetchURLSourceAll object`

                Every URL from this source may be fetched. This is the default.

                - `type: "all"`

              - `BetaManagedAgentsWebFetchURLSourceNone object`

                This source contributes no URLs that may be fetched.

                - `type: "none"`

              - `BetaManagedAgentsWebFetchURLSourceOnly object`

                Only the named tools' results contribute URLs that may be fetched.

                - `type: "only"`

                - `tools: array of BetaManagedAgentsWebFetchURLSourceToolReference`

                  The tools whose results contribute. Between 1 and 128 entries, each with a different name. An empty list is rejected; use "none" to allow no tool's results.

                  - `type: "tool_reference"`

                    Must be "tool_reference".

                  - `name: string`

                    Name of the tool. Compared exactly, so upper and lower case letters are different.

                    minLength: 1, maxLength: 128

              - `BetaManagedAgentsWebFetchURLSourceExcept object`

                Every tool's results contribute URLs that may be fetched, except the named tools' results.

                - `type: "except"`

                - `tools: array of BetaManagedAgentsWebFetchURLSourceToolReference`

                  The tools whose results do not contribute. Between 1 and 128 entries, each with a different name. An empty list is rejected; use "all" to leave out no tool's results.

                  - `type: "tool_reference"`

                    Must be "tool_reference".

                  - `name: string`

                    Name of the tool. Compared exactly, so upper and lower case letters are different.

                    minLength: 1, maxLength: 128

            - `server_tool_results: BetaManagedAgentsWebFetchURLSourceToolFilter or null`

              Which of the web_search and web_fetch tools' results contribute URLs that may be fetched. Null when not set, which allows both.

            - `user_input: BetaManagedAgentsWebFetchURLSourceUserInput or null`

              Whether URLs in the text of user messages may be fetched. Null when not set, which allows them.

              - `BetaManagedAgentsWebFetchURLSourceAll object`

                Every URL from this source may be fetched. This is the default.

              - `BetaManagedAgentsWebFetchURLSourceNone object`

                This source contributes no URLs that may be fetched.

          - `allowed_domains: optional array of string`

          - `blocked_domains: optional array of string`

          - `max_content_tokens: optional number or null`

            format: int32

        - `BetaManagedAgentsWebSearchToolConfig object`

          Configuration for the web_search tool.

          - `type: "web_search"`

          - `enabled: boolean`

          - `name: "web_search"`

          - `permission_policy: BetaManagedAgentsAlwaysAllowPolicy or BetaManagedAgentsAlwaysAskPolicy or BetaManagedAgentsAutoPolicy`

            Permission policy for tool execution.

            - `BetaManagedAgentsAlwaysAllowPolicy object`

              Tool calls are automatically approved without user confirmation.

            - `BetaManagedAgentsAlwaysAskPolicy object`

              Tool calls require user confirmation before execution.

            - `BetaManagedAgentsAutoPolicy object`

              The server decides each tool call individually: it judges, from the tool, its input, and the session content so far, whether the call is safe to execute or high-risk, and evaluates it to allow when judged safe and to deny when judged high-risk. A call the server cannot reach a judgement on evaluates to ask, or for some causes to deny, for example when the organization is out of credits or has reached a spend limit.

          - `allowed_domains: optional array of string`

          - `blocked_domains: optional array of string`

          - `user_location: optional BetaManagedAgentsUserLocation or null`

            Approximate user location for search result localization.

            - `type: "approximate"`

              Location precision. Only "approximate" is supported.

            - `city: optional string or null`

              City name.

              minLength: 1, maxLength: 255

            - `country: optional string or null`

              Two-letter ISO 3166-1 country code, uppercase.

              pattern: ^[A-Z]{2}$

            - `region: optional string or null`

              Region or state name.

              minLength: 1, maxLength: 255

            - `timezone: optional string or null`

              IANA timezone identifier, e.g. "America/Los_Angeles".

              minLength: 1, maxLength: 255

      - `default_config: BetaManagedAgentsAgentToolsetDefaultConfig`

        Resolved default configuration for agent tools.

        - `enabled: boolean`

        - `permission_policy: BetaManagedAgentsAlwaysAllowPolicy or BetaManagedAgentsAlwaysAskPolicy or BetaManagedAgentsAutoPolicy`

          Permission policy for tool execution.

          - `BetaManagedAgentsAlwaysAllowPolicy object`

            Tool calls are automatically approved without user confirmation.

          - `BetaManagedAgentsAlwaysAskPolicy object`

            Tool calls require user confirmation before execution.

          - `BetaManagedAgentsAutoPolicy object`

            The server decides each tool call individually: it judges, from the tool, its input, and the session content so far, whether the call is safe to execute or high-risk, and evaluates it to allow when judged safe and to deny when judged high-risk. A call the server cannot reach a judgement on evaluates to ask, or for some causes to deny, for example when the organization is out of credits or has reached a spend limit.

    - `BetaManagedAgentsMCPToolset object`

      - `type: "mcp_toolset"`

      - `configs: array of BetaManagedAgentsMCPToolConfig`

        - `enabled: boolean`

        - `name: string`

        - `permission_policy: BetaManagedAgentsAlwaysAllowPolicy or BetaManagedAgentsAlwaysAskPolicy or BetaManagedAgentsAutoPolicy`

          Permission policy for tool execution.

          - `BetaManagedAgentsAlwaysAllowPolicy object`

            Tool calls are automatically approved without user confirmation.

          - `BetaManagedAgentsAlwaysAskPolicy object`

            Tool calls require user confirmation before execution.

          - `BetaManagedAgentsAutoPolicy object`

            The server decides each tool call individually: it judges, from the tool, its input, and the session content so far, whether the call is safe to execute or high-risk, and evaluates it to allow when judged safe and to deny when judged high-risk. A call the server cannot reach a judgement on evaluates to ask, or for some causes to deny, for example when the organization is out of credits or has reached a spend limit.

      - `default_config: BetaManagedAgentsMCPToolsetDefaultConfig`

        Resolved default configuration for all tools from an MCP server.

        - `enabled: boolean`

        - `permission_policy: BetaManagedAgentsAlwaysAllowPolicy or BetaManagedAgentsAlwaysAskPolicy or BetaManagedAgentsAutoPolicy`

          Permission policy for tool execution.

          - `BetaManagedAgentsAlwaysAllowPolicy object`

            Tool calls are automatically approved without user confirmation.

          - `BetaManagedAgentsAlwaysAskPolicy object`

            Tool calls require user confirmation before execution.

          - `BetaManagedAgentsAutoPolicy object`

            The server decides each tool call individually: it judges, from the tool, its input, and the session content so far, whether the call is safe to execute or high-risk, and evaluates it to allow when judged safe and to deny when judged high-risk. A call the server cannot reach a judgement on evaluates to ask, or for some causes to deny, for example when the organization is out of credits or has reached a spend limit.

      - `mcp_server_name: string`

    - `BetaManagedAgentsCustomTool object`

      A custom tool as returned in API responses.

      - `type: "custom"`

      - `description: string`

      - `input_schema: BetaManagedAgentsCustomToolInputSchema`

        JSON Schema for custom tool input parameters.

        - `type: "object"`

        - `properties: optional map[unknown] or null`

        - `required: optional array of string or null`

      - `name: string`

      - `permission_policy: optional BetaManagedAgentsAlwaysAllowPolicy or BetaManagedAgentsAlwaysAskPolicy or BetaManagedAgentsAutoPolicy`

        Permission policy for this tool. Can be absent when none was set, which means always_allow.

        - `BetaManagedAgentsAlwaysAllowPolicy object`

          Tool calls are automatically approved without user confirmation.

        - `BetaManagedAgentsAlwaysAskPolicy object`

          Tool calls require user confirmation before execution.

        - `BetaManagedAgentsAutoPolicy object`

          The server decides each tool call individually: it judges, from the tool, its input, and the session content so far, whether the call is safe to execute or high-risk, and evaluates it to allow when judged safe and to deny when judged high-risk. A call the server cannot reach a judgement on evaluates to ask, or for some causes to deny, for example when the organization is out of credits or has reached a spend limit.

    - `BetaManagedAgentsMemoryToolset20261030 object`

      The memory toolset of an agent, with every default filled in.

      - `type: "memory_toolset_20261030"`

      - `configs: array of BetaManagedAgentsMemoryToolConfig`

        The entries the request sent, in its order. Empty if it sent none.

        - `type: BetaManagedAgentsMemoryToolName`

          The same value as `name`.

          - `"memory_list"`

          - `"memory_read"`

          - `"memory_search"`

          - `"memory_write"`

          - `"memory_str_replace"`

          - `"memory_append"`

          - `"memory_delete"`

        - `enabled: boolean`

        - `name: BetaManagedAgentsMemoryToolName`

          Memory tool identifier. `memory_list`, `memory_read` and `memory_search` read. `memory_write`, `memory_str_replace`, `memory_append` and `memory_delete` write.

        - `permission_policy: BetaManagedAgentsAlwaysAllowPolicy or BetaManagedAgentsAlwaysAskPolicy or BetaManagedAgentsAutoPolicy`

          Permission policy for tool execution.

          - `BetaManagedAgentsAlwaysAllowPolicy object`

            Tool calls are automatically approved without user confirmation.

          - `BetaManagedAgentsAlwaysAskPolicy object`

            Tool calls require user confirmation before execution.

          - `BetaManagedAgentsAutoPolicy object`

            The server decides each tool call individually: it judges, from the tool, its input, and the session content so far, whether the call is safe to execute or high-risk, and evaluates it to allow when judged safe and to deny when judged high-risk. A call the server cannot reach a judgement on evaluates to ask, or for some causes to deny, for example when the organization is out of credits or has reached a spend limit.

      - `default_config: BetaManagedAgentsAgentToolsetDefaultConfig`

        Resolved default configuration for agent tools.

  - `updated_at: string`

    When this version was written.

    format: date-time

  - `version: number`

    The agent's current version. Starts at 1 and increments when an update changes the agent.

    format: int32

  - `execution_identity: optional BetaManagedAgentsBedrockExecutionIdentity or null`

    The IAM role that a session of this agent can take when its create-session request names no role (see the text of `execution_identity` on create session), as an object: `{"type": "aws_role", "role_arn": "<role ARN>"}`. This field does not limit the roles of the agent's sessions: a create-session request can name another role. It is not the execution role of the session's sandbox. This field is null only for an agent that was stored with no role, which no request can create.

    - `BetaManagedAgentsAWSRoleExecutionIdentity object`

      An AWS IAM role principal as returned in API responses.

      - `type: "aws_role"`

      - `role_arn: string`

        The IAM role's ARN.

## Example

```bash
curl https://bedrock.$AWS_REGION.amazonaws.com/anthropic/v1/agents/$AGENT_ID/archive \
    -X POST \
    -H 'anthropic-version: 2026-10-21' \
    -H 'anthropic-beta: managed-agents-2026-04-01' \
    --aws-sigv4 "aws:amz:$AWS_REGION:bedrock" \
    --user "$AWS_ACCESS_KEY_ID:$AWS_SECRET_ACCESS_KEY" \
    -H "x-amz-security-token: $AWS_SESSION_TOKEN"
```

### Response (200)

```json
{
  "id": "agent_011CZkYpogX7uDKUyvBTophP",
  "archived_at": null,
  "created_at": "2026-03-15T10:00:00Z",
  "created_by": {
    "arn": "arn:aws:iam::111122223333:role/ExampleRole",
    "role_id": "AROAEXAMPLEID",
    "type": "role_actor"
  },
  "description": "A general-purpose starter agent.",
  "mcp_servers": [
    {
      "gateway_arn": "arn:aws:bedrock-agentcore:us-east-1:111122223333:gateway/example-gateway-a1b2c3d4e5",
      "name": "example-mcp",
      "type": "aws_agentcore_gateway"
    }
  ],
  "metadata": {
    "foo": "bar"
  },
  "model": {
    "id": "us.anthropic.claude-sonnet-5-5",
    "effort": {
      "type": "low"
    },
    "inference_geo": "inference_geo",
    "speed": "standard"
  },
  "multiagent": null,
  "name": "My First Agent",
  "resource_arn": null,
  "skills": [
    {
      "path": "/workspace/skills",
      "type": "sandbox_path"
    }
  ],
  "system": "You are a general-purpose agent that can research, write code, run commands, and use connected tools to complete the user's task end to end.",
  "tools": [
    {
      "configs": [],
      "default_config": {
        "enabled": true,
        "permission_policy": {
          "type": "always_ask"
        }
      },
      "type": "agent_toolset_20260401"
    },
    {
      "configs": [],
      "default_config": {
        "enabled": true,
        "permission_policy": {
          "type": "always_ask"
        }
      },
      "mcp_server_name": "example-mcp",
      "type": "mcp_toolset"
    }
  ],
  "type": "agent",
  "updated_at": "2026-03-15T10:00:00Z",
  "version": 1,
  "execution_identity": {
    "role_arn": "arn:aws:iam::111122223333:role/ExampleAgentRole",
    "type": "aws_role"
  }
}
```