---
title: Archive Agent
url: https://platform.claude.com/docs/en/api/beta/agents/archive
---

# Archive Agent

See the [Amazon Bedrock version](/docs/en/api/http/beta/bedrock/agents/archive.md) of this page.

**POST** `/v1/agents/{agent_id}/archive`

Archive Agent

## Path parameters

- `agent_id: string`

  Unique identifier of the agent to archive.

## Headers

- `"anthropic-version": optional string`

  The version of the Claude API you want to use.

  Read more about versioning and our version history [here](https://platform.claude.com/docs/en/api/versioning?sdk=http).

- `"anthropic-beta": optional array of AnthropicBeta`

  This endpoint is in beta: requests must send `managed-agents-2026-04-01` in this header.

  - `string`

  - `"computer-use-2024-10-22"`

  - `"computer-use-2025-01-24"`

  - `"output-128k-2025-02-19"`

  - `"mcp-client-2025-04-04"`

  - `"mcp-client-2025-11-20"`

  - `"dev-full-thinking-2025-05-14"`

  - `"interleaved-thinking-2025-05-14"`

  - `"code-execution-2025-05-22"`

  - `"context-1m-2025-08-07"`

  - `"context-management-2025-06-27"`

  - `"model-context-window-exceeded-2025-08-26"`

  - `"fast-mode-2026-02-01"`

  - `"output-300k-2026-03-24"`

  - `"user-profiles-2026-03-24"`

  - `"user-profiles-2026-08-18"`

  - `"user-profiles-2026-09-04"`

  - `"advisor-tool-2026-03-01"`

  - `"managed-agents-2026-04-01"`

  - `"dreaming-2026-04-21"`

  - `"thinking-token-count-2026-05-13"`

  - `"server-side-fallback-2026-06-01"`

  - `"server-side-fallback-2026-07-01"`

  - `"fallback-credit-2026-06-01"`

  - `"fallback-credit-2026-07-01"`

  - `"agent-memory-2026-07-22"`

  - `"mid-conversation-tool-changes-2026-07-01"`

  - `"compact-2026-01-12"`

  - `"computer-use-2025-11-24"`

  - `"mcp-tunnels-2026-06-22"`

  - `"structured-outputs-2025-11-13"`

  - `"task-budgets-2026-03-13"`

  - `"thinking-display-updates-2026-08-18"`

  - `"mid-conversation-output-config-2026-07-01"`

  - `"thinking-binding-controls-2026-08-01"`

  - `"mid-conversation-system-clear-at-2026-08-21"`

  - `"compact-2026-09-04"`

  - `"inline-tools-2026-09-15"`

  - `"mcp-client-2026-09-15"`

  - `"ce-plugins-2026-09-01"`

  - `"spend-limit-reads-2026-09-26"`

  - `"telemetry-destinations-2026-08-11"`

  - `"webhooks-2026-10-07"`

  - `"admin-user-sign-out-2026-10-08"`

  - `"message-threads-2026-08-12"`

  - `"analytics-usage-cost-2026-08-24"`

  - `"experimental-claude-tag-2026-10-21"`

  - `"admin-ip-allowlist-2026-10-22"`

  - `"ce-claude-code-managed-settings-2026-10-06"`

  - `"ce-connectors-2026-09-16"`

  - `"ce-project-tags-2026-10-09"`

  - `"efs-2026-10-01"`

  - `"google-managed-data-controls-2026-09-01"`

  - `"mcp-client-2026-11-21"`

  - `"platform-efs-attestation-2026-11-05"`

  - `"resumption-2026-10-08"`

  - `"thinking-display-titles-2026-12-01"`

  - `"user-profiles-billing-2026-10-01"`

- `"anthropic-workspace-id": optional string`

  Optional header to select the Workspace for this request. The value is a Workspace ID (for example, `wrkspc_011CZkZaBF1tNoB5wlCeusgy`).

  Only needed for credentials that can act on more than one Workspace. A credential that belongs to a specific Workspace may omit it; if sent, it must match that Workspace.

## Returns

- `BetaManagedAgentsAgent object`

  A Managed Agents `agent`.

  - `type: "agent"`

  - `id: string`

  - `archived_at: string or null`

    When the agent was archived. Null if not archived.

    format: date-time

  - `created_at: string`

    A timestamp in RFC 3339 format

    format: date-time

  - `description: string or null`

  - `execution_identity: BetaManagedAgentsExecutionIdentity`

    Execution principal for runs of this agent. Always present; `{"type": "service_account"}` when runs carry no customer-named principal.

    - `BetaManagedAgentsAWSRoleExecutionIdentity object`

      An AWS IAM role principal as returned in API responses.

      - `type: "aws_role"`

      - `role_arn: string`

        The IAM role's ARN.

    - `BetaManagedAgentsServiceAccountExecutionIdentity object`

      The Anthropic-managed service account as returned in API responses.

      - `type: "service_account"`

  - `mcp_servers: array of BetaManagedAgentsMCPServerURLDefinition`

    - `type: "url"`

    - `name: string`

    - `url: string`

  - `metadata: map[string]`

  - `model: BetaManagedAgentsModelConfig`

    Model identifier and configuration.

    - `id: BetaManagedAgentsModel`

      The model that will power your agent.

      See [models](https://docs.anthropic.com/en/docs/models-overview) for additional details and options.

      - `"claude-opus-5-6"`

        Powerful intelligence for coding, knowledge work, and long-running agents

      - `"claude-sonnet-5-6"`

        Efficient model for coding and agents

      - `"claude-fable-5-2"`

        Built for the most ambitious work in coding, enterprise workflows, and the sciences

      - `"claude-haiku-5-5"`

        Fastest model for high-volume, real-time tasks

      - `"claude-sonnet-5-5"`

        Efficient model for coding and agents

      - `"claude-opus-5-5"`

        Powerful intelligence for coding, knowledge work, and long-running agents

      - `"claude-fable-5-1"`

        Frontier intelligence for ambitious tasks across coding, scientific discovery, and enterprise workflows

      - `"claude-sonnet-5"`

        Efficient model for coding and agents

      - `"claude-fable-5"`

        Next generation of intelligence for the hardest knowledge work and coding problems

      - `"claude-opus-5"`

        Powerful intelligence for long-running agents and coding

      - `"claude-opus-4-8"`

        Powerful intelligence for long-running agents and coding

      - `"claude-opus-4-7"`

        Powerful intelligence for long-running agents and coding

      - `"claude-opus-4-6"`

        Powerful intelligence for long-running agents and coding

      - `"claude-sonnet-4-6"`

        Best combination of speed and intelligence

      - `"claude-haiku-4-5"`

      - `"claude-haiku-4-5-20251001"`

      - `"claude-opus-4-5"`

        **Deprecated**: Will reach end-of-life on January 22, 2027. Please migrate to claude-opus-5-5. Visit https://docs.anthropic.com/en/docs/resources/model-deprecations for more information.

        Powerful intelligence for long-running agents and coding

      - `"claude-opus-4-5-20251101"`

        **Deprecated**: Will reach end-of-life on January 22, 2027. Please migrate to claude-opus-5-5. Visit https://docs.anthropic.com/en/docs/resources/model-deprecations for more information.

        Powerful intelligence for long-running agents and coding

      - `string`

    - `effort: optional BetaManagedAgentsEffortLow or BetaManagedAgentsEffortMedium or BetaManagedAgentsEffortHigh or 2 more`

      How hard Claude works on each inference call. One of `low`, `medium`, `high`, `xhigh`, `max`. Always present; resolved to the per-model default at save time when not supplied.

      - `BetaManagedAgentsEffortLow object`

        Low effort. Favors latency over reasoning depth.

        - `type: "low"`

      - `BetaManagedAgentsEffortMedium object`

        Medium effort. Balances latency and reasoning depth.

        - `type: "medium"`

      - `BetaManagedAgentsEffortHigh object`

        High effort. Favors reasoning depth.

        - `type: "high"`

      - `BetaManagedAgentsEffortXHigh object`

        Extra-high effort. Not all models accept this level.

        - `type: "xhigh"`

      - `BetaManagedAgentsEffortMax object`

        Maximum effort. Favors reasoning depth over latency.

        - `type: "max"`

    - `inference_geo: optional string`

      Geographic region for model inference. When unset, requests fall through to the workspace's default_inference_geo.

    - `speed: optional "standard" or "fast"`

      Inference speed mode. `fast` provides significantly faster output token generation at premium pricing. Defaults to `standard`. Not all models support `fast`; invalid combinations are rejected at create time.

      - `"standard"`

      - `"fast"`

  - `multiagent: BetaManagedAgentsMultiagent or null`

    Multiagent orchestration configuration. Null when the agent is single-threaded.

    - `BetaManagedAgentsMultiagentCoordinator object`

      Resolved coordinator topology with a concrete agent roster.

      - `type: "coordinator"`

      - `agents: array of BetaManagedAgentsAgentReference or BetaManagedAgentsAdvisor`

        Agents the coordinator may spawn as session threads, each resolved to a specific version.

        - `BetaManagedAgentsAgentReference object`

          A resolved agent reference with a concrete version.

          - `type: "agent"`

          - `id: string`

          - `version: number`

            format: int32

        - `BetaManagedAgentsAdvisor object`

          Platform advisor roster entry: a model the session's primary thread may consult mid-turn.

          - `type: "advisor"`

          - `model: string`

            The advisor model id.

    - `BetaManagedAgentsMultiagent20261001 object`

      Resolved multiagent configuration with three members, each enabled or disabled on its own.

      - `type: "multiagent_20261001"`

      - `advisor: BetaManagedAgentsMultiagentAdvisor`

        Whether the session's primary thread can consult an advisor model.

        - `BetaManagedAgentsMultiagentAdvisorEnabled object`

          The session's primary thread can consult `model` mid-turn.

          - `type: "enabled"`

          - `model: string`

            The advisor model id.

        - `BetaManagedAgentsMultiagentAdvisorDisabled object`

          The agent has no advisor.

          - `type: "disabled"`

      - `subagents: BetaManagedAgentsMultiagentSubagents`

        Whether the agent can spawn session threads.

        - `BetaManagedAgentsMultiagentSubagentsEnabled object`

          The agent can spawn session threads.

          - `type: "enabled"`

          - `inline_agents: BetaManagedAgentsMultiagentInlineAgents`

            Whether the agent can define inline agents, which are not saved, when it spawns session threads.

            - `BetaManagedAgentsMultiagentInlineAgentsEnabled object`

              The agent can define inline agents.

              - `type: "enabled"`

            - `BetaManagedAgentsMultiagentInlineAgentsDisabled object`

              The agent cannot define inline agents.

              - `type: "disabled"`

          - `predefined_agents: array of BetaManagedAgentsAgentReference`

            Predefined agents, which are saved agents that this agent can spawn as session threads, each resolved to a specific version.

            - `type: "agent"`

            - `id: string`

            - `version: number`

              format: int32

        - `BetaManagedAgentsMultiagentSubagentsDisabled object`

          The agent cannot spawn session threads.

          - `type: "disabled"`

      - `workflows: BetaManagedAgentsMultiagentWorkflows`

        Whether the agent can start workflow runs.

        - `BetaManagedAgentsMultiagentWorkflowsEnabled object`

          The agent can start workflow runs.

          - `type: "enabled"`

          - `inline_agents: BetaManagedAgentsMultiagentInlineAgents`

            Whether a run's plan can define inline agents, which are not saved.

          - `predefined_agents: array of BetaManagedAgentsAgentReference`

            Predefined agents, which are saved agents that a run's plan can use, each resolved to a specific version.

            - `type: "agent"`

            - `id: string`

            - `version: number`

              format: int32

        - `BetaManagedAgentsMultiagentWorkflowsDisabled object`

          The agent cannot start workflow runs.

          - `type: "disabled"`

  - `name: string`

  - `skills: array of BetaManagedAgentsAnthropicSkill or BetaManagedAgentsCustomSkill`

    - `BetaManagedAgentsAnthropicSkill object`

      A resolved Anthropic-managed skill.

      - `type: "anthropic"`

      - `skill_id: string`

      - `version: string`

    - `BetaManagedAgentsCustomSkill object`

      A resolved user-created custom skill.

      - `type: "custom"`

      - `skill_id: string`

      - `version: string`

  - `system: string or null`

  - `tools: array of BetaManagedAgentsAgentToolset20260401 or BetaManagedAgentsMCPToolset or BetaManagedAgentsCustomTool`

    - `BetaManagedAgentsAgentToolset20260401 object`

      - `type: "agent_toolset_20260401"`

      - `configs: array of BetaManagedAgentsAgentToolConfig`

        - `BetaManagedAgentsBashToolConfig object`

          Configuration for the bash tool.

          - `type: "bash"`

          - `enabled: boolean`

          - `name: "bash"`

          - `permission_policy: BetaManagedAgentsAlwaysAllowPolicy or BetaManagedAgentsAlwaysAskPolicy or BetaManagedAgentsAutoPolicy`

            Permission policy for tool execution.

            - `BetaManagedAgentsAlwaysAllowPolicy object`

              Tool calls are automatically approved without user confirmation.

              - `type: "always_allow"`

            - `BetaManagedAgentsAlwaysAskPolicy object`

              Tool calls require user confirmation before execution.

              - `type: "always_ask"`

            - `BetaManagedAgentsAutoPolicy object`

              The server decides each tool call individually: it judges, from the tool, its input, and the session content so far, whether the call is safe to execute or high-risk, and evaluates it to allow when judged safe and to deny when judged high-risk. A call the server cannot reach a judgement on evaluates to ask, or for some causes to deny, for example when the organization is out of credits or has reached a spend limit.

              - `type: "auto"`

        - `BetaManagedAgentsEditToolConfig object`

          Configuration for the edit tool.

          - `type: "edit"`

          - `enabled: boolean`

          - `name: "edit"`

          - `permission_policy: BetaManagedAgentsAlwaysAllowPolicy or BetaManagedAgentsAlwaysAskPolicy or BetaManagedAgentsAutoPolicy`

            Permission policy for tool execution.

            - `BetaManagedAgentsAlwaysAllowPolicy object`

              Tool calls are automatically approved without user confirmation.

            - `BetaManagedAgentsAlwaysAskPolicy object`

              Tool calls require user confirmation before execution.

            - `BetaManagedAgentsAutoPolicy object`

              The server decides each tool call individually: it judges, from the tool, its input, and the session content so far, whether the call is safe to execute or high-risk, and evaluates it to allow when judged safe and to deny when judged high-risk. A call the server cannot reach a judgement on evaluates to ask, or for some causes to deny, for example when the organization is out of credits or has reached a spend limit.

        - `BetaManagedAgentsReadToolConfig object`

          Configuration for the read tool.

          - `type: "read"`

          - `enabled: boolean`

          - `name: "read"`

          - `permission_policy: BetaManagedAgentsAlwaysAllowPolicy or BetaManagedAgentsAlwaysAskPolicy or BetaManagedAgentsAutoPolicy`

            Permission policy for tool execution.

            - `BetaManagedAgentsAlwaysAllowPolicy object`

              Tool calls are automatically approved without user confirmation.

            - `BetaManagedAgentsAlwaysAskPolicy object`

              Tool calls require user confirmation before execution.

            - `BetaManagedAgentsAutoPolicy object`

              The server decides each tool call individually: it judges, from the tool, its input, and the session content so far, whether the call is safe to execute or high-risk, and evaluates it to allow when judged safe and to deny when judged high-risk. A call the server cannot reach a judgement on evaluates to ask, or for some causes to deny, for example when the organization is out of credits or has reached a spend limit.

        - `BetaManagedAgentsWriteToolConfig object`

          Configuration for the write tool.

          - `type: "write"`

          - `enabled: boolean`

          - `name: "write"`

          - `permission_policy: BetaManagedAgentsAlwaysAllowPolicy or BetaManagedAgentsAlwaysAskPolicy or BetaManagedAgentsAutoPolicy`

            Permission policy for tool execution.

            - `BetaManagedAgentsAlwaysAllowPolicy object`

              Tool calls are automatically approved without user confirmation.

            - `BetaManagedAgentsAlwaysAskPolicy object`

              Tool calls require user confirmation before execution.

            - `BetaManagedAgentsAutoPolicy object`

              The server decides each tool call individually: it judges, from the tool, its input, and the session content so far, whether the call is safe to execute or high-risk, and evaluates it to allow when judged safe and to deny when judged high-risk. A call the server cannot reach a judgement on evaluates to ask, or for some causes to deny, for example when the organization is out of credits or has reached a spend limit.

        - `BetaManagedAgentsGlobToolConfig object`

          Configuration for the glob tool.

          - `type: "glob"`

          - `enabled: boolean`

          - `name: "glob"`

          - `permission_policy: BetaManagedAgentsAlwaysAllowPolicy or BetaManagedAgentsAlwaysAskPolicy or BetaManagedAgentsAutoPolicy`

            Permission policy for tool execution.

            - `BetaManagedAgentsAlwaysAllowPolicy object`

              Tool calls are automatically approved without user confirmation.

            - `BetaManagedAgentsAlwaysAskPolicy object`

              Tool calls require user confirmation before execution.

            - `BetaManagedAgentsAutoPolicy object`

              The server decides each tool call individually: it judges, from the tool, its input, and the session content so far, whether the call is safe to execute or high-risk, and evaluates it to allow when judged safe and to deny when judged high-risk. A call the server cannot reach a judgement on evaluates to ask, or for some causes to deny, for example when the organization is out of credits or has reached a spend limit.

        - `BetaManagedAgentsGrepToolConfig object`

          Configuration for the grep tool.

          - `type: "grep"`

          - `enabled: boolean`

          - `name: "grep"`

          - `permission_policy: BetaManagedAgentsAlwaysAllowPolicy or BetaManagedAgentsAlwaysAskPolicy or BetaManagedAgentsAutoPolicy`

            Permission policy for tool execution.

            - `BetaManagedAgentsAlwaysAllowPolicy object`

              Tool calls are automatically approved without user confirmation.

            - `BetaManagedAgentsAlwaysAskPolicy object`

              Tool calls require user confirmation before execution.

            - `BetaManagedAgentsAutoPolicy object`

              The server decides each tool call individually: it judges, from the tool, its input, and the session content so far, whether the call is safe to execute or high-risk, and evaluates it to allow when judged safe and to deny when judged high-risk. A call the server cannot reach a judgement on evaluates to ask, or for some causes to deny, for example when the organization is out of credits or has reached a spend limit.

        - `BetaManagedAgentsWebFetchToolConfig object`

          Configuration for the web_fetch tool.

          - `type: "web_fetch"`

          - `enabled: boolean`

          - `name: "web_fetch"`

          - `permission_policy: BetaManagedAgentsAlwaysAllowPolicy or BetaManagedAgentsAlwaysAskPolicy or BetaManagedAgentsAutoPolicy`

            Permission policy for tool execution.

            - `BetaManagedAgentsAlwaysAllowPolicy object`

              Tool calls are automatically approved without user confirmation.

            - `BetaManagedAgentsAlwaysAskPolicy object`

              Tool calls require user confirmation before execution.

            - `BetaManagedAgentsAutoPolicy object`

              The server decides each tool call individually: it judges, from the tool, its input, and the session content so far, whether the call is safe to execute or high-risk, and evaluates it to allow when judged safe and to deny when judged high-risk. A call the server cannot reach a judgement on evaluates to ask, or for some causes to deny, for example when the organization is out of credits or has reached a spend limit.

          - `url_sources: BetaManagedAgentsWebFetchURLSources or null`

            Which sources contribute URLs the tool may fetch, always in the object form. Null when not set, which allows every source.

            - `client_tool_results: BetaManagedAgentsWebFetchURLSourceToolFilter or null`

              Which custom tools' results contribute URLs that may be fetched. Null when not set, which allows every custom tool's results.

              - `BetaManagedAgentsWebFetchURLSourceAll object`

                Every URL from this source may be fetched. This is the default.

                - `type: "all"`

              - `BetaManagedAgentsWebFetchURLSourceNone object`

                This source contributes no URLs that may be fetched.

                - `type: "none"`

              - `BetaManagedAgentsWebFetchURLSourceOnly object`

                Only the named tools' results contribute URLs that may be fetched.

                - `type: "only"`

                - `tools: array of BetaManagedAgentsWebFetchURLSourceToolReference`

                  The tools whose results contribute. Between 1 and 128 entries, each with a different name. An empty list is rejected; use "none" to allow no tool's results.

                  - `type: "tool_reference"`

                    Must be "tool_reference".

                  - `name: string`

                    Name of the tool. Compared exactly, so upper and lower case letters are different.

                    minLength: 1, maxLength: 128

              - `BetaManagedAgentsWebFetchURLSourceExcept object`

                Every tool's results contribute URLs that may be fetched, except the named tools' results.

                - `type: "except"`

                - `tools: array of BetaManagedAgentsWebFetchURLSourceToolReference`

                  The tools whose results do not contribute. Between 1 and 128 entries, each with a different name. An empty list is rejected; use "all" to leave out no tool's results.

                  - `type: "tool_reference"`

                    Must be "tool_reference".

                  - `name: string`

                    Name of the tool. Compared exactly, so upper and lower case letters are different.

                    minLength: 1, maxLength: 128

            - `server_tool_results: BetaManagedAgentsWebFetchURLSourceToolFilter or null`

              Which of the web_search and web_fetch tools' results contribute URLs that may be fetched. Null when not set, which allows both.

            - `user_input: BetaManagedAgentsWebFetchURLSourceUserInput or null`

              Whether URLs in the text of user messages may be fetched. Null when not set, which allows them.

              - `BetaManagedAgentsWebFetchURLSourceAll object`

                Every URL from this source may be fetched. This is the default.

              - `BetaManagedAgentsWebFetchURLSourceNone object`

                This source contributes no URLs that may be fetched.

          - `allowed_domains: optional array of string`

          - `blocked_domains: optional array of string`

          - `max_content_tokens: optional number or null`

            format: int32

        - `BetaManagedAgentsWebSearchToolConfig object`

          Configuration for the web_search tool.

          - `type: "web_search"`

          - `enabled: boolean`

          - `name: "web_search"`

          - `permission_policy: BetaManagedAgentsAlwaysAllowPolicy or BetaManagedAgentsAlwaysAskPolicy or BetaManagedAgentsAutoPolicy`

            Permission policy for tool execution.

            - `BetaManagedAgentsAlwaysAllowPolicy object`

              Tool calls are automatically approved without user confirmation.

            - `BetaManagedAgentsAlwaysAskPolicy object`

              Tool calls require user confirmation before execution.

            - `BetaManagedAgentsAutoPolicy object`

              The server decides each tool call individually: it judges, from the tool, its input, and the session content so far, whether the call is safe to execute or high-risk, and evaluates it to allow when judged safe and to deny when judged high-risk. A call the server cannot reach a judgement on evaluates to ask, or for some causes to deny, for example when the organization is out of credits or has reached a spend limit.

          - `allowed_domains: optional array of string`

          - `blocked_domains: optional array of string`

          - `user_location: optional BetaManagedAgentsUserLocation or null`

            Approximate user location for search result localization.

            - `type: "approximate"`

              Location precision. Only "approximate" is supported.

            - `city: optional string or null`

              City name.

              minLength: 1, maxLength: 255

            - `country: optional string or null`

              Two-letter ISO 3166-1 country code, uppercase.

              pattern: ^[A-Z]{2}$

            - `region: optional string or null`

              Region or state name.

              minLength: 1, maxLength: 255

            - `timezone: optional string or null`

              IANA timezone identifier, e.g. "America/Los_Angeles".

              minLength: 1, maxLength: 255

      - `default_config: BetaManagedAgentsAgentToolsetDefaultConfig`

        Resolved default configuration for agent tools.

        - `enabled: boolean`

        - `permission_policy: BetaManagedAgentsAlwaysAllowPolicy or BetaManagedAgentsAlwaysAskPolicy or BetaManagedAgentsAutoPolicy`

          Permission policy for tool execution.

          - `BetaManagedAgentsAlwaysAllowPolicy object`

            Tool calls are automatically approved without user confirmation.

          - `BetaManagedAgentsAlwaysAskPolicy object`

            Tool calls require user confirmation before execution.

          - `BetaManagedAgentsAutoPolicy object`

            The server decides each tool call individually: it judges, from the tool, its input, and the session content so far, whether the call is safe to execute or high-risk, and evaluates it to allow when judged safe and to deny when judged high-risk. A call the server cannot reach a judgement on evaluates to ask, or for some causes to deny, for example when the organization is out of credits or has reached a spend limit.

    - `BetaManagedAgentsMCPToolset object`

      - `type: "mcp_toolset"`

      - `configs: array of BetaManagedAgentsMCPToolConfig`

        - `enabled: boolean`

        - `name: string`

        - `permission_policy: BetaManagedAgentsAlwaysAllowPolicy or BetaManagedAgentsAlwaysAskPolicy or BetaManagedAgentsAutoPolicy`

          Permission policy for tool execution.

          - `BetaManagedAgentsAlwaysAllowPolicy object`

            Tool calls are automatically approved without user confirmation.

          - `BetaManagedAgentsAlwaysAskPolicy object`

            Tool calls require user confirmation before execution.

          - `BetaManagedAgentsAutoPolicy object`

            The server decides each tool call individually: it judges, from the tool, its input, and the session content so far, whether the call is safe to execute or high-risk, and evaluates it to allow when judged safe and to deny when judged high-risk. A call the server cannot reach a judgement on evaluates to ask, or for some causes to deny, for example when the organization is out of credits or has reached a spend limit.

      - `default_config: BetaManagedAgentsMCPToolsetDefaultConfig`

        Resolved default configuration for all tools from an MCP server.

        - `enabled: boolean`

        - `permission_policy: BetaManagedAgentsAlwaysAllowPolicy or BetaManagedAgentsAlwaysAskPolicy or BetaManagedAgentsAutoPolicy`

          Permission policy for tool execution.

          - `BetaManagedAgentsAlwaysAllowPolicy object`

            Tool calls are automatically approved without user confirmation.

          - `BetaManagedAgentsAlwaysAskPolicy object`

            Tool calls require user confirmation before execution.

          - `BetaManagedAgentsAutoPolicy object`

            The server decides each tool call individually: it judges, from the tool, its input, and the session content so far, whether the call is safe to execute or high-risk, and evaluates it to allow when judged safe and to deny when judged high-risk. A call the server cannot reach a judgement on evaluates to ask, or for some causes to deny, for example when the organization is out of credits or has reached a spend limit.

      - `mcp_server_name: string`

    - `BetaManagedAgentsCustomTool object`

      A custom tool as returned in API responses.

      - `type: "custom"`

      - `description: string`

      - `input_schema: BetaManagedAgentsCustomToolInputSchema`

        JSON Schema for custom tool input parameters.

        - `type: "object"`

        - `properties: optional map[unknown] or null`

        - `required: optional array of string or null`

      - `name: string`

      - `permission_policy: optional BetaManagedAgentsAlwaysAllowPolicy or BetaManagedAgentsAlwaysAskPolicy or BetaManagedAgentsAutoPolicy`

        Permission policy for this tool. Can be absent when none was set, which means always_allow.

        - `BetaManagedAgentsAlwaysAllowPolicy object`

          Tool calls are automatically approved without user confirmation.

        - `BetaManagedAgentsAlwaysAskPolicy object`

          Tool calls require user confirmation before execution.

        - `BetaManagedAgentsAutoPolicy object`

          The server decides each tool call individually: it judges, from the tool, its input, and the session content so far, whether the call is safe to execute or high-risk, and evaluates it to allow when judged safe and to deny when judged high-risk. A call the server cannot reach a judgement on evaluates to ask, or for some causes to deny, for example when the organization is out of credits or has reached a spend limit.

  - `updated_at: string`

    A timestamp in RFC 3339 format

    format: date-time

  - `version: number`

    The agent's current version. Starts at 1 and increments when the agent is modified.

    format: int32

## Example

```bash
curl https://api.anthropic.com/v1/agents/$AGENT_ID/archive \
    -X POST \
    -H 'Content-Length: 0' \
    -H 'anthropic-version: 2026-10-21' \
    -H 'anthropic-beta: managed-agents-2026-04-01' \
    -H "Authorization: Bearer $ANTHROPIC_API_KEY"
```

### Response (200)

```json
{
  "id": "agent_011CZkYpogX7uDKUyvBTophP",
  "archived_at": null,
  "created_at": "2026-03-15T10:00:00Z",
  "description": "A general-purpose starter agent.",
  "execution_identity": {
    "type": "service_account"
  },
  "mcp_servers": [
    {
      "name": "example-mcp",
      "type": "url",
      "url": "https://example-server.modelcontextprotocol.io/sse"
    }
  ],
  "metadata": {
    "foo": "bar"
  },
  "model": {
    "id": "claude-opus-5-5",
    "effort": {
      "type": "low"
    },
    "inference_geo": "inference_geo",
    "speed": "standard"
  },
  "multiagent": null,
  "name": "My First Agent",
  "skills": [
    {
      "skill_id": "xlsx",
      "type": "anthropic",
      "version": "1"
    },
    {
      "skill_id": "skill_011CZkZFNu9hAbo3jZPRgTmx",
      "type": "custom",
      "version": "2"
    }
  ],
  "system": "You are a general-purpose agent that can research, write code, run commands, and use connected tools to complete the user's task end to end.",
  "tools": [
    {
      "configs": [],
      "default_config": {
        "enabled": true,
        "permission_policy": {
          "type": "always_ask"
        }
      },
      "type": "agent_toolset_20260401"
    }
  ],
  "type": "agent",
  "updated_at": "2026-03-15T10:00:00Z",
  "version": 1
}
```

## Example (Claude Platform on AWS)

```bash
curl https://aws-external-anthropic.$AWS_REGION.api.aws/v1/agents/$AGENT_ID/archive \
    -X POST \
    -H 'anthropic-version: 2026-10-21' \
    -H 'anthropic-beta: managed-agents-2026-04-01' \
    --aws-sigv4 "aws:amz:$AWS_REGION:aws-external-anthropic" \
    --user "$AWS_ACCESS_KEY_ID:$AWS_SECRET_ACCESS_KEY" \
    -H "x-amz-security-token: $AWS_SESSION_TOKEN" \
    -H "anthropic-workspace-id: $ANTHROPIC_AWS_WORKSPACE_ID"
```

## Example (Google Cloud, Anthropic managed)

```bash
curl https://claude.googleapis.com/v1/projects/$ANTHROPIC_GOOGLE_CLOUD_PROJECT/locations/global/workspaces/$ANTHROPIC_GOOGLE_CLOUD_WORKSPACE_ID/invoke/v1/agents/$AGENT_ID/archive \
    -X POST \
    -H 'Content-Length: 0' \
    -H 'anthropic-version: 2026-10-21' \
    -H 'anthropic-beta: managed-agents-2026-04-01' \
    -H "Authorization: Bearer $(gcloud auth application-default print-access-token)"
```