---
title: Archive Deployment
url: https://platform.claude.com/docs/en/api/beta/deployments/archive
---

# Archive Deployment

**POST** `/v1/deployments/{deployment_id}/archive`

Archive Deployment

## Path parameters

- `deployment_id: string`

  Unique identifier of the deployment to archive.

## Headers

- `"anthropic-version": optional string`

  The version of the Claude API you want to use.

  Read more about versioning and our version history [here](https://platform.claude.com/docs/en/api/versioning?sdk=http).

- `"anthropic-beta": optional array of AnthropicBeta`

  This endpoint is in beta: requests must send `managed-agents-2026-04-01` in this header.

  - `string`

  - `"computer-use-2024-10-22"`

  - `"computer-use-2025-01-24"`

  - `"output-128k-2025-02-19"`

  - `"mcp-client-2025-04-04"`

  - `"mcp-client-2025-11-20"`

  - `"dev-full-thinking-2025-05-14"`

  - `"interleaved-thinking-2025-05-14"`

  - `"code-execution-2025-05-22"`

  - `"context-1m-2025-08-07"`

  - `"context-management-2025-06-27"`

  - `"model-context-window-exceeded-2025-08-26"`

  - `"fast-mode-2026-02-01"`

  - `"output-300k-2026-03-24"`

  - `"user-profiles-2026-03-24"`

  - `"user-profiles-2026-08-18"`

  - `"user-profiles-2026-09-04"`

  - `"advisor-tool-2026-03-01"`

  - `"managed-agents-2026-04-01"`

  - `"dreaming-2026-04-21"`

  - `"thinking-token-count-2026-05-13"`

  - `"server-side-fallback-2026-06-01"`

  - `"server-side-fallback-2026-07-01"`

  - `"fallback-credit-2026-06-01"`

  - `"fallback-credit-2026-07-01"`

  - `"agent-memory-2026-07-22"`

  - `"mid-conversation-tool-changes-2026-07-01"`

  - `"compact-2026-01-12"`

  - `"computer-use-2025-11-24"`

  - `"mcp-tunnels-2026-06-22"`

  - `"structured-outputs-2025-11-13"`

  - `"task-budgets-2026-03-13"`

  - `"thinking-display-updates-2026-08-18"`

  - `"mid-conversation-output-config-2026-07-01"`

  - `"thinking-binding-controls-2026-08-01"`

  - `"mid-conversation-system-clear-at-2026-08-21"`

  - `"compact-2026-09-04"`

  - `"inline-tools-2026-09-15"`

  - `"mcp-client-2026-09-15"`

  - `"ce-plugins-2026-09-01"`

  - `"spend-limit-reads-2026-09-26"`

  - `"telemetry-destinations-2026-08-11"`

  - `"webhooks-2026-10-07"`

  - `"admin-user-sign-out-2026-10-08"`

  - `"message-threads-2026-08-12"`

  - `"analytics-usage-cost-2026-08-24"`

  - `"experimental-claude-tag-2026-10-21"`

  - `"admin-ip-allowlist-2026-10-22"`

  - `"ce-claude-code-managed-settings-2026-10-06"`

  - `"ce-connectors-2026-09-16"`

  - `"ce-project-tags-2026-10-09"`

  - `"efs-2026-10-01"`

  - `"google-managed-data-controls-2026-09-01"`

  - `"mcp-client-2026-11-21"`

  - `"platform-efs-attestation-2026-11-05"`

  - `"resumption-2026-10-08"`

  - `"thinking-display-titles-2026-12-01"`

  - `"user-profiles-billing-2026-10-01"`

- `"anthropic-workspace-id": optional string`

  Optional header to select the Workspace for this request. The value is a Workspace ID (for example, `wrkspc_011CZkZaBF1tNoB5wlCeusgy`).

  Only needed for credentials that can act on more than one Workspace. A credential that belongs to a specific Workspace may omit it; if sent, it must match that Workspace.

## Returns

- `BetaManagedAgentsDeployment object`

  A deployment is a configured instance of an agent — it binds the agent to everything needed to run it autonomously: an environment, credentials, initial events, and an optional schedule.

  - `type: "deployment"`

  - `id: string`

    Unique identifier for this deployment.

  - `agent: BetaManagedAgentsAgentReference`

    Reference to the agent this deployment runs, resolved to a concrete version.

    - `type: "agent"`

    - `id: string`

    - `version: number`

      format: int32

  - `archived_at: string or null`

    Time the deployment was archived. Null if not archived.

    format: date-time

  - `async_tools: BetaManagedAgentsSessionAsyncTools`

    Whether the agent can keep working and respond to messages while its tool calls run. Applies to each session created from this deployment.

    - `BetaManagedAgentsSessionAsyncToolsEnabled object`

      The agent can keep working while its tool calls run.

      - `type: "enabled"`

    - `BetaManagedAgentsSessionAsyncToolsDisabled object`

      The agent waits for the results of its tool calls before resuming work.

      - `type: "disabled"`

  - `created_at: string`

    Time the deployment was created.

    format: date-time

  - `description: string or null`

    Description of what the deployment does.

  - `environment_id: string`

    ID of the `environment` where sessions run.

  - `initial_events: array of BetaManagedAgentsDeploymentInitialEvent`

    Events sent to each session immediately after creation.

    - `BetaManagedAgentsDeploymentUserMessageEvent object`

      A user message sent to the session.

      - `type: "user.message"`

      - `content: array of BetaManagedAgentsTextBlock or BetaManagedAgentsImageBlock or BetaManagedAgentsDocumentBlock or BetaManagedAgentsRedactedBlock`

        Array of content blocks for the user message.

        - `BetaManagedAgentsTextBlock object`

          Regular text content.

          - `type: "text"`

          - `text: string`

            The text content.

            minLength: 1

        - `BetaManagedAgentsImageBlock object`

          Image content specified directly as base64 data or as a reference via a URL.

          - `type: "image"`

          - `source: BetaManagedAgentsBase64ImageSource or BetaManagedAgentsURLImageSource or BetaManagedAgentsFileImageSource`

            The source of the image data.

            - `BetaManagedAgentsBase64ImageSource object`

              Base64-encoded image data.

              - `type: "base64"`

              - `data: string`

                Base64-encoded image data.

                minLength: 1

              - `media_type: string`

                MIME type of the image (e.g., "image/png", "image/jpeg", "image/gif", "image/webp").

                minLength: 1

            - `BetaManagedAgentsURLImageSource object`

              Image referenced by URL.

              - `type: "url"`

              - `url: string`

                URL of the image to fetch.

                minLength: 1

            - `BetaManagedAgentsFileImageSource object`

              Image referenced by file ID.

              - `type: "file"`

              - `file_id: string`

                ID of a previously uploaded file.

                minLength: 1

        - `BetaManagedAgentsDocumentBlock object`

          Document content, either specified directly as base64 data, as text, or as a reference via a URL.

          - `type: "document"`

          - `source: BetaManagedAgentsBase64DocumentSource or BetaManagedAgentsPlainTextDocumentSource or BetaManagedAgentsURLDocumentSource or BetaManagedAgentsFileDocumentSource`

            The source of the document data.

            - `BetaManagedAgentsBase64DocumentSource object`

              Base64-encoded document data.

              - `type: "base64"`

              - `data: string`

                Base64-encoded document data.

                minLength: 1

              - `media_type: string`

                MIME type of the document (e.g., "application/pdf").

                minLength: 1

            - `BetaManagedAgentsPlainTextDocumentSource object`

              Plain text document content.

              - `type: "text"`

              - `data: string`

                The plain text content.

                minLength: 1

              - `media_type: "text/plain"`

                MIME type of the text content. Must be "text/plain".

            - `BetaManagedAgentsURLDocumentSource object`

              Document referenced by URL.

              - `type: "url"`

              - `url: string`

                URL of the document to fetch.

                minLength: 1

            - `BetaManagedAgentsFileDocumentSource object`

              Document referenced by file ID.

              - `type: "file"`

              - `file_id: string`

                ID of a previously uploaded file.

                minLength: 1

          - `context: optional string or null`

            Additional context about the document for the model.

          - `title: optional string or null`

            The title of the document.

        - `BetaManagedAgentsRedactedBlock object`

          Placeholder for content withheld by Anthropic model policy.

          - `type: "redacted"`

    - `BetaManagedAgentsDeploymentUserDefineOutcomeEvent object`

      An outcome the agent should work toward. The agent begins work on receipt.

      - `type: "user.define_outcome"`

      - `description: string`

        What the agent should produce. This is the task specification.

      - `rubric: BetaManagedAgentsFileRubric or BetaManagedAgentsTextRubric`

        How to grade the outcome. Text or file reference.

        - `BetaManagedAgentsFileRubric object`

          Rubric referenced by a file uploaded via the Files API.

          - `type: "file"`

          - `file_id: string`

            ID of the rubric file.

        - `BetaManagedAgentsTextRubric object`

          Rubric content provided inline as text.

          - `type: "text"`

          - `content: string`

            Rubric content. Plain text or markdown — the grader treats it as freeform text.

      - `max_iterations: optional number or null`

        Eval→revision cycles before giving up. Default 3, max 20.

        format: int32

    - `BetaManagedAgentsDeploymentSystemMessageEvent object`

      Privileged context for the accompanying turn and all subsequent turns, appended to the session's system context as a `role: "system"` turn rather than replacing the top-level system prompt.

      - `type: "system.message"`

      - `content: array of BetaManagedAgentsSystemContentBlock`

        System content blocks to append. Text-only.

        - `type: "text"`

        - `text: string`

          The text content.

          minLength: 1

  - `metadata: map[string]`

    Arbitrary key-value metadata. Maximum 16 pairs.

  - `name: string`

    Human-readable name.

  - `paused_reason: BetaManagedAgentsDeploymentPausedReason or null`

    Why the deployment is `paused`. Non-null exactly when `status` is `paused`; null otherwise.

    - `BetaManagedAgentsManualDeploymentPausedReason object`

      The caller invoked the pause endpoint on the deployment.

      - `type: "manual"`

    - `BetaManagedAgentsErrorDeploymentPausedReason object`

      A scheduled fire recorded a failed run whose error auto-pauses the deployment.

      - `type: "error"`

      - `error: BetaManagedAgentsDeploymentPausedReasonErrorObject`

        The failed run's error.

        - `BetaManagedAgentsEnvironmentArchivedDeploymentPausedReasonErrorObject object`

          The deployment's environment was archived.

          - `type: "environment_archived_error"`

        - `BetaManagedAgentsAgentArchivedDeploymentPausedReasonErrorObject object`

          The deployment's agent was archived.

          - `type: "agent_archived_error"`

        - `BetaManagedAgentsEnvironmentNotFoundDeploymentPausedReasonErrorObject object`

          The deployment's environment no longer exists.

          - `type: "environment_not_found_error"`

        - `BetaManagedAgentsVaultNotFoundDeploymentPausedReasonErrorObject object`

          A vault referenced by the deployment no longer exists.

          - `type: "vault_not_found_error"`

        - `BetaManagedAgentsFileNotFoundDeploymentPausedReasonErrorObject object`

          A file resource referenced by the deployment no longer exists.

          - `type: "file_not_found_error"`

        - `BetaManagedAgentsSessionResourceNotFoundDeploymentPausedReasonErrorObject object`

          A referenced resource no longer exists and its kind was not reported.

          - `type: "session_resource_not_found_error"`

        - `BetaManagedAgentsWorkspaceArchivedDeploymentPausedReasonErrorObject object`

          The deployment's workspace was archived.

          - `type: "workspace_archived_error"`

        - `BetaManagedAgentsOrganizationDisabledDeploymentPausedReasonErrorObject object`

          The deployment's organization is disabled.

          - `type: "organization_disabled_error"`

        - `BetaManagedAgentsMemoryStoreArchivedDeploymentPausedReasonErrorObject object`

          A memory store referenced by the deployment is archived.

          - `type: "memory_store_archived_error"`

        - `BetaManagedAgentsSkillNotFoundDeploymentPausedReasonErrorObject object`

          A skill referenced by the deployment's agent no longer exists.

          - `type: "skill_not_found_error"`

        - `BetaManagedAgentsVaultArchivedDeploymentPausedReasonErrorObject object`

          A vault referenced by the deployment is archived.

          - `type: "vault_archived_error"`

        - `BetaManagedAgentsUnknownDeploymentPausedReasonErrorObject object`

          An unrecognized error auto-paused the deployment. A fallback variant; matches a run whose `error.type` is `unknown_error`.

          - `type: "unknown_error"`

        - `BetaManagedAgentsSelfHostedResourcesUnsupportedDeploymentPausedReasonErrorObject object`

          The deployment configures resources, but its environment is self-hosted and cannot mount them.

          - `type: "self_hosted_resources_unsupported_error"`

        - `BetaManagedAgentsMCPEgressBlockedDeploymentPausedReasonErrorObject object`

          An MCP server host used by the deployment's agent is blocked by the environment's network policy.

          - `type: "mcp_egress_blocked_error"`

  - `resources: array of BetaManagedAgentsSessionResourceConfig`

    Resources attached to sessions created from this deployment. Echoes the input minus write-only credentials.

    - `BetaManagedAgentsGitHubRepositoryResourceConfig object`

      A GitHub repository mounted into each session's container. The authorization token is write-only and never returned.

      - `type: "github_repository"`

      - `url: string`

        Github URL of the repository

      - `checkout: optional BetaManagedAgentsBranchCheckout or BetaManagedAgentsCommitCheckout or null`

        Branch or commit to check out. Defaults to the repository's default branch.

        - `BetaManagedAgentsBranchCheckout object`

          - `type: "branch"`

          - `name: string`

            Branch name to check out.

            minLength: 1, maxLength: 255

        - `BetaManagedAgentsCommitCheckout object`

          - `type: "commit"`

          - `sha: string`

            Full commit SHA to check out.

            minLength: 7, maxLength: 64, pattern: ^[0-9a-fA-F]+$

      - `mount_path: optional string or null`

        Mount path in the container. Defaults to `/workspace/<repo-name>`.

    - `BetaManagedAgentsFileResourceConfig object`

      A file mounted into each session's container.

      - `type: "file"`

      - `file_id: string`

        ID of a previously uploaded file.

      - `mount_path: optional string or null`

        Mount path in the container. Defaults to `/mnt/session/uploads/<file_id>`.

    - `BetaManagedAgentsMemoryStoreResourceConfig object`

      A memory store attached to each session created from this deployment.

      - `type: "memory_store"`

      - `memory_store_id: string`

        The memory store ID (memstore_...). Must belong to the caller's organization and workspace.

      - `access: optional "read_write" or "read_only" or null`

        Access mode for the mounted store. Defaults to `read_write`. `read_only` mounts the store as a read-only filesystem.

        - `"read_write"`

        - `"read_only"`

      - `instructions: optional string or null`

        Per-attachment guidance for the agent on how to use this store. Rendered into the memory section of the system prompt. Max 4096 chars.

  - `schedule: BetaManagedAgentsSchedule or null`

    Recurring cron schedule. Presence enables scheduled execution; null means manual-only. Includes computed timestamps (next fire times, last run) on the cron variant.

    - `type: "cron"`

    - `expression: string`

      5-field POSIX cron expression: minute hour day-of-month month day-of-week (e.g., "0 9 * * 1-5" for weekdays at 9am). Day-of-week is 0-7 where 0 and 7 both mean Sunday. Extended cron syntax - seconds or year fields, and the special characters L, W, #, and ? - is not supported, nor are predefined shortcuts (@daily).

      minLength: 1, maxLength: 256

    - `timezone: string`

      IANA timezone identifier (e.g., "America/Los_Angeles", "UTC").

      minLength: 1

    - `last_run_at: optional string or null`

      Time the most recent scheduled run actually started. Null until one completes; preserved after the deployment is archived. Manual runs do not update this.

      format: date-time

    - `upcoming_runs_at: optional array of string`

      Up to 5 timestamps of upcoming cron occurrences. Non-empty for active and paused deployments (reflects what the schedule would do if unpaused); empty once the deployment is archived (`archived_at` set). Each fire is offset by a small per-schedule jitter, so a run will actually start at or shortly after its listed time.

  - `status: BetaManagedAgentsDeploymentStatus`

    Computed status of the deployment: `active` or `paused`. Archived deployments report `active` with `archived_at` set.

    - `"active"`

      The deployment is active and can run sessions. Archived deployments also report this status; check `archived_at` to distinguish them.

    - `"paused"`

      The deployment is paused. Autonomous triggers are suppressed; manual runs are still permitted.

  - `updated_at: string`

    Time the deployment was last updated.

    format: date-time

  - `vault_ids: array of string`

    Vault IDs supplying stored credentials for sessions created from this deployment.

  - `budget: optional BetaManagedAgentsBudgetLimit or null`

    Spend ceiling stamped onto each session created from this deployment. Absent when no budget is set.

    - `type: "limit"`

    - `max_list_cost: BetaMonetaryAmount`

      Maximum list cost the session may accrue. List price is used regardless of any negotiated discount, so the cap fires at or before the actual charge.

      - `amount: string`

        Amount in minor units of the currency, as an integer decimal string with no leading zeros: "2500" is $25.00 and "50" is fifty cents. A string rather than a number so no float rounding is ever applied.

        maxLength: 19, pattern: ^(0|[1-9]\d*)$

      - `currency: BetaCurrency`

        Uppercase ISO-4217 currency code. `USD` is the only currency currently supported; the accepted set is closed and grows only when a new currency is priced.

## Example

```bash
curl https://api.anthropic.com/v1/deployments/$DEPLOYMENT_ID/archive \
    -X POST \
    -H 'Content-Length: 0' \
    -H 'anthropic-version: 2026-10-21' \
    -H 'anthropic-beta: managed-agents-2026-04-01' \
    -H "Authorization: Bearer $ANTHROPIC_API_KEY"
```

### Response (200)

```json
{
  "id": "depl_011CZkZcDH3vPqd7xnEfwTai",
  "agent": {
    "id": "agent_011CZkYpogX7uDKUyvBTophP",
    "type": "agent",
    "version": 1
  },
  "archived_at": null,
  "async_tools": {
    "type": "disabled"
  },
  "created_at": "2026-03-15T10:00:00Z",
  "description": "Compiles yesterday's orders into a report every weekday morning.",
  "environment_id": "env_011CZkZ9X2dpNyB7HsEFoRfW",
  "initial_events": [
    {
      "content": [
        {
          "text": "Compile yesterday's orders into report.md.",
          "type": "text"
        }
      ],
      "type": "user.message"
    }
  ],
  "metadata": {},
  "name": "Daily order report",
  "paused_reason": null,
  "resources": [],
  "schedule": {
    "expression": "0 9 * * 1-5",
    "timezone": "America/Los_Angeles",
    "type": "cron",
    "last_run_at": "2026-03-16T16:00:09Z",
    "upcoming_runs_at": [
      "2026-03-17T16:00:00Z",
      "2026-03-18T16:00:00Z"
    ]
  },
  "status": "active",
  "type": "deployment",
  "updated_at": "2026-03-15T10:00:00Z",
  "vault_ids": [
    "vlt_011CZkZDLs7fYzm1hXNPeRjv"
  ],
  "budget": {
    "max_list_cost": {
      "amount": "2500",
      "currency": "USD"
    },
    "type": "limit"
  }
}
```

## Example (Claude Platform on AWS)

```bash
curl https://aws-external-anthropic.$AWS_REGION.api.aws/v1/deployments/$DEPLOYMENT_ID/archive \
    -X POST \
    -H 'anthropic-version: 2026-10-21' \
    -H 'anthropic-beta: managed-agents-2026-04-01' \
    --aws-sigv4 "aws:amz:$AWS_REGION:aws-external-anthropic" \
    --user "$AWS_ACCESS_KEY_ID:$AWS_SECRET_ACCESS_KEY" \
    -H "x-amz-security-token: $AWS_SESSION_TOKEN" \
    -H "anthropic-workspace-id: $ANTHROPIC_AWS_WORKSPACE_ID"
```

## Example (Google Cloud, Anthropic managed)

```bash
curl https://claude.googleapis.com/v1/projects/$ANTHROPIC_GOOGLE_CLOUD_PROJECT/locations/global/workspaces/$ANTHROPIC_GOOGLE_CLOUD_WORKSPACE_ID/invoke/v1/deployments/$DEPLOYMENT_ID/archive \
    -X POST \
    -H 'Content-Length: 0' \
    -H 'anthropic-version: 2026-10-21' \
    -H 'anthropic-beta: managed-agents-2026-04-01' \
    -H "Authorization: Bearer $(gcloud auth application-default print-access-token)"
```