---
title: Archive Environment
url: https://platform.claude.com/docs/en/api/beta/environments/archive
---

# Archive Environment

**POST** `/v1/environments/{environment_id}/archive`

Archive an environment by ID. Archived environments cannot be used to create new sessions.

## Path parameters

- `environment_id: string`

## Headers

- `"anthropic-version": optional string`

  The version of the Claude API you want to use.

  Read more about versioning and our version history [here](https://platform.claude.com/docs/en/api/versioning?sdk=http).

- `"anthropic-beta": optional array of AnthropicBeta`

  Optional header to specify the beta version(s) you want to use.

  - `string`

  - `"computer-use-2024-10-22"`

  - `"computer-use-2025-01-24"`

  - `"output-128k-2025-02-19"`

  - `"mcp-client-2025-04-04"`

  - `"mcp-client-2025-11-20"`

  - `"dev-full-thinking-2025-05-14"`

  - `"interleaved-thinking-2025-05-14"`

  - `"code-execution-2025-05-22"`

  - `"context-1m-2025-08-07"`

  - `"context-management-2025-06-27"`

  - `"model-context-window-exceeded-2025-08-26"`

  - `"fast-mode-2026-02-01"`

  - `"output-300k-2026-03-24"`

  - `"user-profiles-2026-03-24"`

  - `"user-profiles-2026-08-18"`

  - `"user-profiles-2026-09-04"`

  - `"advisor-tool-2026-03-01"`

  - `"managed-agents-2026-04-01"`

  - `"dreaming-2026-04-21"`

  - `"thinking-token-count-2026-05-13"`

  - `"server-side-fallback-2026-06-01"`

  - `"server-side-fallback-2026-07-01"`

  - `"fallback-credit-2026-06-01"`

  - `"fallback-credit-2026-07-01"`

  - `"agent-memory-2026-07-22"`

  - `"mid-conversation-tool-changes-2026-07-01"`

  - `"compact-2026-01-12"`

  - `"computer-use-2025-11-24"`

  - `"mcp-tunnels-2026-06-22"`

  - `"structured-outputs-2025-11-13"`

  - `"task-budgets-2026-03-13"`

  - `"thinking-display-updates-2026-08-18"`

  - `"mid-conversation-output-config-2026-07-01"`

  - `"thinking-binding-controls-2026-08-01"`

  - `"mid-conversation-system-clear-at-2026-08-21"`

  - `"compact-2026-09-04"`

  - `"inline-tools-2026-09-15"`

  - `"mcp-client-2026-09-15"`

  - `"ce-plugins-2026-09-01"`

  - `"spend-limit-reads-2026-09-26"`

  - `"telemetry-destinations-2026-08-11"`

  - `"webhooks-2026-10-07"`

  - `"admin-user-sign-out-2026-10-08"`

  - `"message-threads-2026-08-12"`

  - `"analytics-usage-cost-2026-08-24"`

  - `"experimental-claude-tag-2026-10-21"`

  - `"admin-ip-allowlist-2026-10-22"`

  - `"ce-claude-code-managed-settings-2026-10-06"`

  - `"ce-connectors-2026-09-16"`

  - `"ce-project-tags-2026-10-09"`

  - `"efs-2026-10-01"`

  - `"google-managed-data-controls-2026-09-01"`

  - `"mcp-client-2026-11-21"`

  - `"platform-efs-attestation-2026-11-05"`

  - `"resumption-2026-10-08"`

  - `"thinking-display-titles-2026-12-01"`

  - `"user-profiles-billing-2026-10-01"`

- `"anthropic-workspace-id": optional string`

  Optional header to select the Workspace for this request. The value is a Workspace ID (for example, `wrkspc_011CZkZaBF1tNoB5wlCeusgy`).

  Only needed for credentials that can act on more than one Workspace. A credential that belongs to a specific Workspace may omit it; if sent, it must match that Workspace.

## Returns

- `BetaEnvironment object`

  Unified Environment resource for both cloud and self-hosted environments.

  - `type: "environment"`

    The type of object (always 'environment')

    default: environment

  - `id: string`

    Environment identifier (e.g., 'env_...')

  - `archived_at: string or null`

    RFC 3339 timestamp when environment was archived, or null if not archived

  - `config: BetaCloudConfig or BetaSelfHostedConfig`

    Environment configuration (either Anthropic Cloud or self-hosted)

    - `BetaCloudConfig object`

      `cloud` environment configuration.

      - `type: "cloud"`

        Environment type

      - `networking: BetaUnrestrictedNetwork or BetaLimitedNetwork`

        Network configuration policy.

        - `BetaUnrestrictedNetwork object`

          Unrestricted network access.

          - `type: "unrestricted"`

            Network policy type

        - `BetaLimitedNetwork object`

          Limited network access.

          - `type: "limited"`

            Network policy type

          - `allow_mcp_servers: boolean`

            Permits outbound access to MCP server endpoints configured on the agent, beyond those listed in the `allowed_hosts` array.

          - `allow_package_managers: boolean`

            Permits outbound access to public package registries (PyPI, npm, etc.) beyond those listed in the `allowed_hosts` array.

          - `allowed_hosts: array of string`

            Specifies domains the container can reach.

      - `packages: BetaPackages`

        Package manager configuration.

        - `type: optional "packages"`

          Package configuration type

          default: packages

        - `apt: array of string`

          Ubuntu/Debian packages to install

        - `cargo: array of string`

          Rust packages to install

        - `gem: array of string`

          Ruby packages to install

        - `go: array of string`

          Go packages to install

        - `npm: array of string`

          Node.js packages to install

        - `pip: array of string`

          Python packages to install

    - `BetaSelfHostedConfig object`

      Configuration for self-hosted environments.

      - `type: "self_hosted"`

        Environment type

  - `created_at: string`

    RFC 3339 timestamp when environment was created

  - `description: string or null`

    User-provided description for the environment; null when unset

  - `metadata: map[string]`

    User-provided metadata key-value pairs

  - `name: string`

    Human-readable name for the environment

  - `updated_at: string`

    RFC 3339 timestamp when environment was last updated

  - `scope: optional "organization" or "account"`

    The visibility scope for this environment. 'organization' means visible to all accounts. 'account' means visible only to the owning account.

    - `"organization"`

    - `"account"`

## Errors

Any method can also return the general [HTTP errors](https://platform.claude.com/docs/en/api/errors?sdk=http).

Each code below is the value of `error.details.error_code` in the response body.

- `claude_code_key_creator_not_member` (HTTP status 400)

  The API key belongs to the Claude Code workspace, and the user who created it is no longer a member of the organization or of that workspace.

- `organization_on_hold` (HTTP status 400)

  Anthropic has disabled the organization for trust and safety reasons. An organization disabled for any other reason, such as billing, does not get this code. `appeal_url`, when present, is where the organization can appeal.

## Example

```bash
curl https://api.anthropic.com/v1/environments/$ENVIRONMENT_ID/archive \
    -X POST \
    -H 'Content-Length: 0' \
    -H 'anthropic-version: 2026-10-21' \
    -H 'anthropic-beta: managed-agents-2026-04-01' \
    -H "Authorization: Bearer $ANTHROPIC_API_KEY"
```

### Response (200)

```json
{
  "id": "env_011CZkZ9X2dpNyB7HsEFoRfW",
  "archived_at": null,
  "config": {
    "networking": {
      "allow_mcp_servers": false,
      "allow_package_managers": true,
      "allowed_hosts": [
        "api.example.com"
      ],
      "type": "limited"
    },
    "packages": {
      "apt": [],
      "cargo": [],
      "gem": [],
      "go": [],
      "npm": [],
      "pip": [
        "pandas",
        "numpy"
      ],
      "type": "packages"
    },
    "type": "cloud"
  },
  "created_at": "2026-03-15T10:00:00Z",
  "description": "Python environment with data-analysis packages.",
  "metadata": {},
  "name": "python-data-analysis",
  "type": "environment",
  "updated_at": "2026-03-15T10:00:00Z",
  "scope": "organization"
}
```

## Example (Claude Platform on AWS)

```bash
curl https://aws-external-anthropic.$AWS_REGION.api.aws/v1/environments/$ENVIRONMENT_ID/archive \
    -X POST \
    -H 'anthropic-version: 2026-10-21' \
    -H 'anthropic-beta: managed-agents-2026-04-01' \
    --aws-sigv4 "aws:amz:$AWS_REGION:aws-external-anthropic" \
    --user "$AWS_ACCESS_KEY_ID:$AWS_SECRET_ACCESS_KEY" \
    -H "x-amz-security-token: $AWS_SESSION_TOKEN" \
    -H "anthropic-workspace-id: $ANTHROPIC_AWS_WORKSPACE_ID"
```

## Example (Google Cloud, Anthropic managed)

```bash
curl https://claude.googleapis.com/v1/projects/$ANTHROPIC_GOOGLE_CLOUD_PROJECT/locations/global/workspaces/$ANTHROPIC_GOOGLE_CLOUD_WORKSPACE_ID/invoke/v1/environments/$ENVIRONMENT_ID/archive \
    -X POST \
    -H 'Content-Length: 0' \
    -H 'anthropic-version: 2026-10-21' \
    -H 'anthropic-beta: managed-agents-2026-04-01' \
    -H "Authorization: Bearer $(gcloud auth application-default print-access-token)"
```