---
title: Archive Federation Issuer
url: https://platform.claude.com/docs/en/api/beta/organization/federation/issuers/archive
---

# Archive Federation Issuer

**POST** `/v1/organizations/federation_issuers/{federation_issuer_id}/archive`

**Requires an OAuth access token with the `org:admin` scope**, from `ant auth login --scope org:admin` or a workload identity federation rule; Admin API keys are not accepted. See [Manage WIF with the Admin API](https://platform.claude.com/docs/en/manage-claude/wif-admin-api?sdk=http).

Archive a federation issuer.

Idempotent; re-archiving returns the issuer with its original
`archived_at`. Rejected with 400 if any live (non-archived) federation
rule still references the issuer; archive those rules first (a rule's
issuer cannot be changed), or recreate them against another issuer.

## Path parameters

- `federation_issuer_id: string`

  ID of the federation issuer to archive.

## Headers

- `"anthropic-version": optional string`

  The version of the Claude API you want to use.

  Read more about versioning and our version history [here](https://platform.claude.com/docs/en/api/versioning?sdk=http).

- `"anthropic-beta": optional array of AnthropicBeta`

  Optional header to specify the beta version(s) you want to use.

  - `string`

  - `"computer-use-2024-10-22"`

  - `"computer-use-2025-01-24"`

  - `"output-128k-2025-02-19"`

  - `"mcp-client-2025-04-04"`

  - `"mcp-client-2025-11-20"`

  - `"dev-full-thinking-2025-05-14"`

  - `"interleaved-thinking-2025-05-14"`

  - `"code-execution-2025-05-22"`

  - `"context-1m-2025-08-07"`

  - `"context-management-2025-06-27"`

  - `"model-context-window-exceeded-2025-08-26"`

  - `"fast-mode-2026-02-01"`

  - `"output-300k-2026-03-24"`

  - `"user-profiles-2026-03-24"`

  - `"user-profiles-2026-08-18"`

  - `"user-profiles-2026-09-04"`

  - `"advisor-tool-2026-03-01"`

  - `"managed-agents-2026-04-01"`

  - `"dreaming-2026-04-21"`

  - `"thinking-token-count-2026-05-13"`

  - `"server-side-fallback-2026-06-01"`

  - `"server-side-fallback-2026-07-01"`

  - `"fallback-credit-2026-06-01"`

  - `"fallback-credit-2026-07-01"`

  - `"agent-memory-2026-07-22"`

  - `"mid-conversation-tool-changes-2026-07-01"`

  - `"compact-2026-01-12"`

  - `"computer-use-2025-11-24"`

  - `"mcp-tunnels-2026-06-22"`

  - `"structured-outputs-2025-11-13"`

  - `"task-budgets-2026-03-13"`

  - `"thinking-display-updates-2026-08-18"`

  - `"mid-conversation-output-config-2026-07-01"`

  - `"thinking-binding-controls-2026-08-01"`

  - `"mid-conversation-system-clear-at-2026-08-21"`

  - `"compact-2026-09-04"`

  - `"inline-tools-2026-09-15"`

  - `"mcp-client-2026-09-15"`

  - `"ce-plugins-2026-09-01"`

  - `"spend-limit-reads-2026-09-26"`

  - `"telemetry-destinations-2026-08-11"`

  - `"webhooks-2026-10-07"`

  - `"admin-user-sign-out-2026-10-08"`

  - `"message-threads-2026-08-12"`

  - `"analytics-usage-cost-2026-08-24"`

  - `"experimental-claude-tag-2026-10-21"`

  - `"admin-ip-allowlist-2026-10-22"`

  - `"ce-claude-code-managed-settings-2026-10-06"`

  - `"ce-connectors-2026-09-16"`

  - `"ce-project-tags-2026-10-09"`

  - `"efs-2026-10-01"`

  - `"google-managed-data-controls-2026-09-01"`

  - `"mcp-client-2026-11-21"`

  - `"platform-efs-attestation-2026-11-05"`

  - `"resumption-2026-10-08"`

  - `"thinking-display-titles-2026-12-01"`

  - `"user-profiles-billing-2026-10-01"`

## Returns

- `BetaFederationIssuer object`

  Registered external OIDC identity provider.

  Records an external IdP the organization trusts for the RFC 7523
  jwt-bearer grant. The `issuer_url` must match the JWT `iss` claim exactly.

  - `type: "federation_issuer"`

    default: federation_issuer

  - `id: string`

    Tagged ID of the federation issuer.

  - `archived_at: string or null`

    If set, all rules referencing this issuer reject token exchange.

    format: date-time

  - `archived_by_actor_id: string or null`

    Tagged ID (`user_`/`svac_`) of the actor that archived this issuer.

  - `check_jti: boolean`

    Whether the jwt-bearer exchange enforces JTI single-use (replay protection) for tokens from this issuer. Applies only to assertions carrying a `jti` claim; tokens without one are accepted without single-use enforcement.

  - `created_at: string`

    When this issuer was created.

    format: date-time

  - `created_by_actor_id: string or null`

    Tagged ID (`user_`/`svac_`) of the actor that created this issuer.

  - `issuer_url: string`

    The `iss` claim value. Incoming JWTs must match exactly.

  - `jwks: BetaJWKSDiscovery or BetaJWKSExplicitURL or BetaJWKSInline`

    How signing keys are obtained for signature verification.

    - `BetaJWKSDiscovery object`

      JWKS via the issuer's OIDC discovery document.

      - `type: "discovery"`

      - `ca_cert_pem: optional string or null`

        Optional custom CA (PEM) for TLS verification of the JWKS fetch.

        maxLength: 8192

      - `discovery_base: optional string or null`

        Set when the discovery URL differs from `issuer_url`.

    - `BetaJWKSExplicitURL object`

      JWKS fetched from a fixed endpoint.

      - `type: "explicit_url"`

      - `url: string`

        JWKS endpoint.

        minLength: 1

      - `ca_cert_pem: optional string or null`

        Optional custom CA (PEM) for TLS verification of the JWKS fetch.

        maxLength: 8192

    - `BetaJWKSInline object`

      JWKS supplied directly; no network fetch.

      - `type: "inline"`

      - `keys: array of map[unknown]`

        Inline JWK objects.

        minItems: 1

  - `jwks_polling_disabled_at: string or null`

    If set, Anthropic's JWKS poller has paused polling for this issuer after repeated fetch failures. Re-enable by sending `jwks_polling_disabled: false` via the issuer update endpoint (POST) once the upstream JWKS endpoint is fixed. You may need a Console session for this if the issuer backs a rule with any scope other than `workspace:developer` or `workspace:inference`. See [Permissions and constraints](https://platform.claude.com/docs/en/manage-claude/wif-admin-api?sdk=http#permissions-and-constraints).

    format: date-time

  - `max_jwt_lifetime_seconds: number`

    Maximum allowed iat→exp spread for assertions from this issuer (1-176400 seconds, i.e. up to 49h). Assertions must carry both `iat` and `exp`; a missing `iat` is rejected.

  - `name: string`

    Admin-chosen slug identifier.

  - `poll_status: BetaFederationIssuerPollStatus or null`

    Live state of Anthropic's JWKS polling for this issuer. Populated on both single-issuer retrieval and list responses, including archived issuers. Typically null for inline-key issuers (no polling), or when poll status is temporarily unavailable or polling has not started yet.

    - `consecutive_failures: number`

      Consecutive fetch failures since the last success.

    - `last_fetched_at: string or null`

      When the last successful fetch completed.

      format: date-time

    - `next_poll_at: string or null`

      When the next fetch is scheduled. Null if paused.

      format: date-time

  - `updated_at: string`

    When this issuer was last updated.

    format: date-time

  - `updated_by_actor_id: string or null`

    Tagged ID (`user_`/`svac_`) of the actor that last updated this issuer.

## Errors

Any method can also return the general [HTTP errors](https://platform.claude.com/docs/en/api/errors?sdk=http).

Each code below is the value of `error.details.error_code` in the response body.

- `sandbox_egress_restricted` (HTTP status 403)

  The request came from a Claude sandbox with restricted network access, which is not allowed to make this request. Send it from outside the sandbox, or from a sandbox with unrestricted network access.

## Example

```bash
curl https://api.anthropic.com/v1/organizations/federation_issuers/$FEDERATION_ISSUER_ID/archive \
    -X POST \
    -H 'Content-Length: 0' \
    -H 'anthropic-version: 2026-10-21' \
    -H "Authorization: Bearer $ANTHROPIC_API_KEY"
```

### Response (200)

```json
{
  "id": "fdis_01SDCCSbTxrXDpWc1phhtcfK",
  "archived_at": "2019-12-27T18:11:19.117Z",
  "archived_by_actor_id": "archived_by_actor_id",
  "check_jti": true,
  "created_at": "2024-10-30T23:58:27.427722Z",
  "created_by_actor_id": "created_by_actor_id",
  "issuer_url": "https://token.actions.githubusercontent.com",
  "jwks": {
    "type": "discovery",
    "ca_cert_pem": "ca_cert_pem",
    "discovery_base": "discovery_base"
  },
  "jwks_polling_disabled_at": "2019-12-27T18:11:19.117Z",
  "max_jwt_lifetime_seconds": 0,
  "name": "github-actions",
  "poll_status": {
    "consecutive_failures": 0,
    "last_fetched_at": "2019-12-27T18:11:19.117Z",
    "next_poll_at": "2019-12-27T18:11:19.117Z"
  },
  "type": "federation_issuer",
  "updated_at": "2024-10-30T23:58:27.427722Z",
  "updated_by_actor_id": "updated_by_actor_id"
}
```