---
title: Archive Federation Rule
url: https://platform.claude.com/docs/en/api/beta/organization/federation/rules/archive
---

# Archive Federation Rule

**POST** `/v1/organizations/federation_rules/{federation_rule_id}/archive`

**Requires an OAuth access token with the `org:admin` scope**, from `ant auth login --scope org:admin` or a workload identity federation rule; Admin API keys are not accepted. See [Manage WIF with the Admin API](https://platform.claude.com/docs/en/manage-claude/wif-admin-api?sdk=http).

Archive a federation rule.

Token exchange through this rule stops immediately. Idempotent;
re-archiving returns the rule with its original `archived_at`. Archiving
clears the rule's workspace targeting (`workspace_id` and
`workspace_ids` are emptied). Tokens already minted before archive
remain valid until they expire. With an OAuth token, you can
manage rules whose `oauth_scope` is `workspace:developer` or
`workspace:inference`. For other scopes, you may need a Console session. See
[Permissions and
constraints](https://platform.claude.com/docs/en/manage-claude/wif-admin-api?sdk=http#permissions-and-constraints).

## Path parameters

- `federation_rule_id: string`

  ID of the federation rule to archive.

## Headers

- `"anthropic-version": optional string`

  The version of the Claude API you want to use.

  Read more about versioning and our version history [here](https://platform.claude.com/docs/en/api/versioning?sdk=http).

- `"anthropic-beta": optional array of AnthropicBeta`

  Optional header to specify the beta version(s) you want to use.

  - `string`

  - `"computer-use-2024-10-22"`

  - `"computer-use-2025-01-24"`

  - `"output-128k-2025-02-19"`

  - `"mcp-client-2025-04-04"`

  - `"mcp-client-2025-11-20"`

  - `"dev-full-thinking-2025-05-14"`

  - `"interleaved-thinking-2025-05-14"`

  - `"code-execution-2025-05-22"`

  - `"context-1m-2025-08-07"`

  - `"context-management-2025-06-27"`

  - `"model-context-window-exceeded-2025-08-26"`

  - `"fast-mode-2026-02-01"`

  - `"output-300k-2026-03-24"`

  - `"user-profiles-2026-03-24"`

  - `"user-profiles-2026-08-18"`

  - `"user-profiles-2026-09-04"`

  - `"advisor-tool-2026-03-01"`

  - `"managed-agents-2026-04-01"`

  - `"dreaming-2026-04-21"`

  - `"thinking-token-count-2026-05-13"`

  - `"server-side-fallback-2026-06-01"`

  - `"server-side-fallback-2026-07-01"`

  - `"fallback-credit-2026-06-01"`

  - `"fallback-credit-2026-07-01"`

  - `"agent-memory-2026-07-22"`

  - `"mid-conversation-tool-changes-2026-07-01"`

  - `"compact-2026-01-12"`

  - `"computer-use-2025-11-24"`

  - `"mcp-tunnels-2026-06-22"`

  - `"structured-outputs-2025-11-13"`

  - `"task-budgets-2026-03-13"`

  - `"thinking-display-updates-2026-08-18"`

  - `"mid-conversation-output-config-2026-07-01"`

  - `"thinking-binding-controls-2026-08-01"`

  - `"mid-conversation-system-clear-at-2026-08-21"`

  - `"compact-2026-09-04"`

  - `"inline-tools-2026-09-15"`

  - `"mcp-client-2026-09-15"`

  - `"ce-plugins-2026-09-01"`

  - `"spend-limit-reads-2026-09-26"`

  - `"telemetry-destinations-2026-08-11"`

  - `"webhooks-2026-10-07"`

  - `"admin-user-sign-out-2026-10-08"`

  - `"message-threads-2026-08-12"`

  - `"analytics-usage-cost-2026-08-24"`

  - `"experimental-claude-tag-2026-10-21"`

  - `"admin-ip-allowlist-2026-10-22"`

  - `"ce-claude-code-managed-settings-2026-10-06"`

  - `"ce-connectors-2026-09-16"`

  - `"ce-project-tags-2026-10-09"`

  - `"efs-2026-10-01"`

  - `"google-managed-data-controls-2026-09-01"`

  - `"mcp-client-2026-11-21"`

  - `"platform-efs-attestation-2026-11-05"`

  - `"resumption-2026-10-08"`

  - `"thinking-display-titles-2026-12-01"`

  - `"user-profiles-billing-2026-10-01"`

## Returns

- `BetaFederationRule object`

  Authorization rule binding an external OIDC identity to Anthropic.

  Evaluates the match conditions and mints an OAuth access token for the
  resolved target, scoped to a single workspace where the rule is enabled
  (chosen by the caller at exchange time when the rule is enabled for more
  than one). For rules enabled via `workspace_ids` or
  `applies_to_all_workspaces`, the target service account must be a member
  of that workspace (it is implicitly a member of the default workspace);
  rules carrying only the legacy `workspace_id` binding do not enforce
  this.

  - `type: "federation_rule"`

    default: federation_rule

  - `id: string`

    Tagged ID of the federation rule.

  - `applies_to_all_workspaces: boolean`

    When true, this rule is enabled for every workspace in the org (including ones created after the rule). `workspace_ids` is ignored at exchange time.

  - `archived_at: string or null`

    If set, this rule is archived and rejects token exchange.

    format: date-time

  - `archived_by_actor_id: string or null`

    Tagged ID (`user_`/`svac_`) of the actor that archived this rule.

  - `attributes: map[string] or null`

    CEL expressions extracting named values from claims. Not yet supported; always null.

  - `created_at: string`

    When this rule was created.

    format: date-time

  - `created_by_actor_id: string or null`

    Tagged ID (`user_`/`svac_`) of the actor that created this rule.

  - `description: string or null`

    Optional free-text description.

  - `issuer_id: string`

    Tagged ID of the issuer whose tokens this rule accepts.

  - `issuer_name: string or null`

    Issuer's display name at read time.

  - `match: BetaFederationRuleMatch`

    Conditions the verified JWT must satisfy for this rule to apply. All populated matcher fields must pass.

    - `audience: optional string or null`

      Exact match against the `aud` claim (any element if array). When omitted, the JWT's `aud` must still equal Anthropic's expected audience for the issuer; setting this field overrides that default.

      maxLength: 1024

    - `claims: optional map[string] or null`

      Exact-match `{claim: value}` pairs against top-level claims. Only string-valued claims can be matched; use `condition` for non-string claims.

    - `condition: optional string or null`

      CEL expression over claims for logic the structural fields can't express. Must evaluate to a boolean and may reference only the `claims` variable; a constant-true expression (such as `true`) is rejected with 400.

      maxLength: 4096

    - `subject_prefix: optional string or null`

      Match the verified JWT `sub` claim. Exact match unless the value ends with `*`, in which case it is a prefix match. Example: `repo:my-org/my-repo:ref:refs/heads/main`.

      maxLength: 1024

  - `name: string`

    Admin-chosen slug identifier.

  - `oauth_scope: string`

    Space-separated OAuth scopes granted on the minted token.

  - `target: BetaServiceAccountTarget`

    What this rule targets. Check `type` before reading the other fields. Tokens minted via a rule whose target `type` is `service_account` act as that service account.

    - `type: "service_account"`

    - `service_account_id: string`

      Tagged ID of the service account to mint tokens for.

    - `service_account_name: optional string or null`

      Service account's display name at read time. Ignored on writes.

  - `token_lifetime_seconds: number`

    Lifetime in seconds of access tokens minted via this rule. Minted tokens are capped at `max(60, min(this value, 2 × remaining assertion validity))` seconds.

  - `updated_at: string`

    When this rule was last updated.

    format: date-time

  - `updated_by_actor_id: string or null`

    Tagged ID (`user_`/`svac_`) of the actor that last updated this rule.

  - `workspace_id: string or null`

    Legacy single-workspace binding. Prefer `workspace_ids` and the `/federation_rules/{federation_rule_id}/workspaces` sub-resource for managing workspace enablement.

  - `workspace_ids: array of string`

    Tagged IDs of the workspaces this rule is enabled for. May be empty for older rules that only carry the legacy `workspace_id` binding. Ignored at exchange time when `applies_to_all_workspaces` is true (the list may still be non-empty).

## Errors

Any method can also return the general [HTTP errors](https://platform.claude.com/docs/en/api/errors?sdk=http).

Each code below is the value of `error.details.error_code` in the response body.

- `sandbox_egress_restricted` (HTTP status 403)

  The request came from a Claude sandbox with restricted network access, which is not allowed to make this request. Send it from outside the sandbox, or from a sandbox with unrestricted network access.

## Example

```bash
curl https://api.anthropic.com/v1/organizations/federation_rules/$FEDERATION_RULE_ID/archive \
    -X POST \
    -H 'Content-Length: 0' \
    -H 'anthropic-version: 2026-10-21' \
    -H "Authorization: Bearer $ANTHROPIC_API_KEY"
```

### Response (200)

```json
{
  "id": "fdrl_01SDCCSbTxrXDpWc1phhtcfK",
  "applies_to_all_workspaces": true,
  "archived_at": "2019-12-27T18:11:19.117Z",
  "archived_by_actor_id": "archived_by_actor_id",
  "attributes": {
    "foo": "string"
  },
  "created_at": "2024-10-30T23:58:27.427722Z",
  "created_by_actor_id": "created_by_actor_id",
  "description": "description",
  "issuer_id": "issuer_id",
  "issuer_name": "issuer_name",
  "match": {
    "audience": "audience",
    "claims": {
      "foo": "string"
    },
    "condition": "condition",
    "subject_prefix": "subject_prefix"
  },
  "name": "prod-deploy-pipeline",
  "oauth_scope": "oauth_scope",
  "target": {
    "service_account_id": "svac_01SDCCSbTxrXDpWc1phhtcfK",
    "type": "service_account",
    "service_account_name": "service_account_name"
  },
  "token_lifetime_seconds": 0,
  "type": "federation_rule",
  "updated_at": "2024-10-30T23:58:27.427722Z",
  "updated_by_actor_id": "updated_by_actor_id",
  "workspace_id": "workspace_id",
  "workspace_ids": [
    "string"
  ]
}
```