---
title: Archive Service Account
url: https://platform.claude.com/docs/en/api/beta/organization/service_accounts/archive
---

# Archive Service Account

**POST** `/v1/organizations/service_accounts/{service_account_id}/archive`

**Requires an OAuth access token with the `org:admin` scope**, from `ant auth login --scope org:admin` or a workload identity federation rule; Admin API keys are not accepted. See [Manage WIF with the Admin API](https://platform.claude.com/docs/en/manage-claude/wif-admin-api?sdk=http).

Archive a service account.

Idempotent; re-archiving returns the service account with its original
`archived_at`. Rejected with 400 if any live (non-archived) federation
rule still targets this service account, same as issuer archival; archive
those rules first or change their target to another service account.

## Path parameters

- `service_account_id: string`

  ID of the service account to archive.

## Headers

- `"anthropic-version": optional string`

  The version of the Claude API you want to use.

  Read more about versioning and our version history [here](https://platform.claude.com/docs/en/api/versioning?sdk=http).

- `"anthropic-beta": optional array of AnthropicBeta`

  Optional header to specify the beta version(s) you want to use.

  - `string`

  - `"computer-use-2024-10-22"`

  - `"computer-use-2025-01-24"`

  - `"output-128k-2025-02-19"`

  - `"mcp-client-2025-04-04"`

  - `"mcp-client-2025-11-20"`

  - `"dev-full-thinking-2025-05-14"`

  - `"interleaved-thinking-2025-05-14"`

  - `"code-execution-2025-05-22"`

  - `"context-1m-2025-08-07"`

  - `"context-management-2025-06-27"`

  - `"model-context-window-exceeded-2025-08-26"`

  - `"fast-mode-2026-02-01"`

  - `"output-300k-2026-03-24"`

  - `"user-profiles-2026-03-24"`

  - `"user-profiles-2026-08-18"`

  - `"user-profiles-2026-09-04"`

  - `"advisor-tool-2026-03-01"`

  - `"managed-agents-2026-04-01"`

  - `"dreaming-2026-04-21"`

  - `"thinking-token-count-2026-05-13"`

  - `"server-side-fallback-2026-06-01"`

  - `"server-side-fallback-2026-07-01"`

  - `"fallback-credit-2026-06-01"`

  - `"fallback-credit-2026-07-01"`

  - `"agent-memory-2026-07-22"`

  - `"mid-conversation-tool-changes-2026-07-01"`

  - `"compact-2026-01-12"`

  - `"computer-use-2025-11-24"`

  - `"mcp-tunnels-2026-06-22"`

  - `"structured-outputs-2025-11-13"`

  - `"task-budgets-2026-03-13"`

  - `"thinking-display-updates-2026-08-18"`

  - `"mid-conversation-output-config-2026-07-01"`

  - `"thinking-binding-controls-2026-08-01"`

  - `"mid-conversation-system-clear-at-2026-08-21"`

  - `"compact-2026-09-04"`

  - `"inline-tools-2026-09-15"`

  - `"mcp-client-2026-09-15"`

  - `"ce-plugins-2026-09-01"`

  - `"spend-limit-reads-2026-09-26"`

  - `"telemetry-destinations-2026-08-11"`

  - `"webhooks-2026-10-07"`

  - `"admin-user-sign-out-2026-10-08"`

  - `"message-threads-2026-08-12"`

  - `"analytics-usage-cost-2026-08-24"`

  - `"experimental-claude-tag-2026-10-21"`

  - `"admin-ip-allowlist-2026-10-22"`

  - `"ce-claude-code-managed-settings-2026-10-06"`

  - `"ce-connectors-2026-09-16"`

  - `"ce-project-tags-2026-10-09"`

  - `"efs-2026-10-01"`

  - `"google-managed-data-controls-2026-09-01"`

  - `"mcp-client-2026-11-21"`

  - `"platform-efs-attestation-2026-11-05"`

  - `"resumption-2026-10-08"`

  - `"thinking-display-titles-2026-12-01"`

  - `"user-profiles-billing-2026-10-01"`

## Returns

- `BetaServiceAccount object`

  Named non-human identity within the caller's organization.

  A service account is a pure identity: name + org. Authorization lives on
  whatever references it (federation rules).

  - `type: "service_account"`

    default: service_account

  - `id: string`

    Tagged ID of the service account.

  - `archived_at: string or null`

    If set, this service account is archived.

    format: date-time

  - `archived_by_actor_id: string or null`

    Tagged ID (`user_`/`svac_`) of the actor that archived this service account.

  - `created_at: string`

    When this service account was created.

    format: date-time

  - `created_by_actor_id: string or null`

    Tagged ID (`user_`/`svac_`) of the actor that created this service account.

  - `description: string or null`

    Optional free-text description.

  - `name: string`

    Admin-chosen slug identifier.

  - `organization_role: "admin" or "developer"`

    Org-level role. A token with `org:admin` scope can do only what the service account's roles allow. Rules granting `org:admin` are managed in the Console.

    - `"admin"`

    - `"developer"`

  - `updated_at: string`

    When this service account was last updated.

    format: date-time

  - `updated_by_actor_id: string or null`

    Tagged ID (`user_`/`svac_`) of the actor that last updated this service account.

## Errors

Any method can also return the general [HTTP errors](https://platform.claude.com/docs/en/api/errors?sdk=http).

Each code below is the value of `error.details.error_code` in the response body.

- `api_key_requester_unconfirmed` (HTTP status 403)

  The API could not confirm that this request came from your organization, so it refused a change to an API key. If you were updating an API key, the key did not change. If you were archiving a service account, it is archived, but some of its API keys are not. If you were removing a user, they are still a member, but they may be signed out and some of their API keys may be turned off. It is safe to send the same request again. If the error continues, contact Anthropic support and give them the `request_id` from this response.

- `sandbox_egress_restricted` (HTTP status 403)

  The request came from a Claude sandbox with restricted network access, which is not allowed to make this request. Send it from outside the sandbox, or from a sandbox with unrestricted network access.

## Example

```bash
curl https://api.anthropic.com/v1/organizations/service_accounts/$SERVICE_ACCOUNT_ID/archive \
    -X POST \
    -H 'Content-Length: 0' \
    -H 'anthropic-version: 2026-10-21' \
    -H "Authorization: Bearer $ANTHROPIC_API_KEY"
```

### Response (200)

```json
{
  "id": "svac_01SDCCSbTxrXDpWc1phhtcfK",
  "archived_at": "2019-12-27T18:11:19.117Z",
  "archived_by_actor_id": "archived_by_actor_id",
  "created_at": "2024-10-30T23:58:27.427722Z",
  "created_by_actor_id": "created_by_actor_id",
  "description": "description",
  "name": "ci-deploy-bot",
  "organization_role": "admin",
  "type": "service_account",
  "updated_at": "2024-10-30T23:58:27.427722Z",
  "updated_by_actor_id": "updated_by_actor_id"
}
```