---
title: Archive Session (Amazon Bedrock)
url: https://platform.claude.com/docs/en/api/beta/bedrock/sessions/archive
---

# Archive Session (Amazon Bedrock)

**POST** `/anthropic/v1/sessions/{session_id}/archive`

Archive Session

## Path parameters

- `session_id: string`

  Unique identifier of the session to archive.

## Headers

- `"anthropic-version": optional string`

  The version of the Claude API you want to use.

  Read more about versioning and our version history [here](https://platform.claude.com/docs/en/api/versioning?sdk=http).

- `"anthropic-beta": optional array of AnthropicBeta`

  This endpoint is in beta: requests must send `managed-agents-2026-04-01` in this header.

  - `string`

  - `"computer-use-2024-10-22"`

  - `"computer-use-2025-01-24"`

  - `"output-128k-2025-02-19"`

  - `"mcp-client-2025-04-04"`

  - `"mcp-client-2025-11-20"`

  - `"dev-full-thinking-2025-05-14"`

  - `"interleaved-thinking-2025-05-14"`

  - `"code-execution-2025-05-22"`

  - `"context-1m-2025-08-07"`

  - `"context-management-2025-06-27"`

  - `"model-context-window-exceeded-2025-08-26"`

  - `"fast-mode-2026-02-01"`

  - `"output-300k-2026-03-24"`

  - `"user-profiles-2026-03-24"`

  - `"user-profiles-2026-08-18"`

  - `"user-profiles-2026-09-04"`

  - `"advisor-tool-2026-03-01"`

  - `"managed-agents-2026-04-01"`

  - `"dreaming-2026-04-21"`

  - `"thinking-token-count-2026-05-13"`

  - `"server-side-fallback-2026-06-01"`

  - `"server-side-fallback-2026-07-01"`

  - `"fallback-credit-2026-06-01"`

  - `"fallback-credit-2026-07-01"`

  - `"agent-memory-2026-07-22"`

  - `"mid-conversation-tool-changes-2026-07-01"`

  - `"compact-2026-01-12"`

  - `"computer-use-2025-11-24"`

  - `"mcp-tunnels-2026-06-22"`

  - `"structured-outputs-2025-11-13"`

  - `"task-budgets-2026-03-13"`

  - `"thinking-display-updates-2026-08-18"`

  - `"mid-conversation-output-config-2026-07-01"`

  - `"thinking-binding-controls-2026-08-01"`

  - `"mid-conversation-system-clear-at-2026-08-21"`

  - `"compact-2026-09-04"`

  - `"inline-tools-2026-09-15"`

  - `"mcp-client-2026-09-15"`

  - `"ce-plugins-2026-09-01"`

  - `"spend-limit-reads-2026-09-26"`

  - `"telemetry-destinations-2026-08-11"`

  - `"webhooks-2026-10-07"`

  - `"admin-user-sign-out-2026-10-08"`

  - `"message-threads-2026-08-12"`

  - `"analytics-usage-cost-2026-08-24"`

  - `"experimental-claude-tag-2026-10-21"`

  - `"admin-ip-allowlist-2026-10-22"`

  - `"ce-claude-code-managed-settings-2026-10-06"`

  - `"ce-connectors-2026-09-16"`

  - `"ce-project-tags-2026-10-09"`

  - `"efs-2026-10-01"`

  - `"google-managed-data-controls-2026-09-01"`

  - `"mcp-client-2026-11-21"`

  - `"platform-efs-attestation-2026-11-05"`

  - `"resumption-2026-10-08"`

  - `"thinking-display-titles-2026-12-01"`

  - `"user-profiles-billing-2026-10-01"`

## Returns

- `BetaManagedAgentsBedrockSession object`

  A Managed Agents `session` on Amazon Bedrock.

  - `type: "session"`

  - `id: string`

    Unique identifier of the session.

    maxLength: 64, pattern: ^sesn_(local_)?01[1-9A-HJ-NP-Za-km-z]{22,}$

  - `agent: BetaManagedAgentsBedrockSessionAgent`

    The session's copy of its agent.

    - `type: "agent"`

    - `id: string`

      Unique identifier of the agent.

    - `description: string or null`

      Description of what the agent does. Null if unset.

    - `mcp_servers: array of BetaManagedAgentsGatewayMCPServer`

      MCP servers the agent connects to.

      - `BetaManagedAgentsAWSAgentCoreGatewayMCPServer object`

        MCP server connection through an Amazon Bedrock AgentCore gateway as returned in API responses.

        - `type: "aws_agentcore_gateway"`

        - `gateway_arn: string`

          ARN of the gateway.

        - `name: string`

          Unique name of this server, referenced by mcp_toolset configurations.

    - `model: BetaManagedAgentsModelConfig`

      Model the agent uses.

      - `id: BetaManagedAgentsModel`

        The model that will power your agent.

        See [models](https://docs.anthropic.com/en/docs/models-overview) for additional details and options.

        - `"claude-opus-5-6"`

          Powerful intelligence for coding, knowledge work, and long-running agents

        - `"claude-sonnet-5-6"`

          Efficient model for coding and agents

        - `"claude-fable-5-2"`

          Built for the most ambitious work in coding, enterprise workflows, and the sciences

        - `"claude-haiku-5-5"`

          Fastest model for high-volume, real-time tasks

        - `"claude-sonnet-5-5"`

          Efficient model for coding and agents

        - `"claude-opus-5-5"`

          Powerful intelligence for coding, knowledge work, and long-running agents

        - `"claude-fable-5-1"`

          Frontier intelligence for ambitious tasks across coding, scientific discovery, and enterprise workflows

        - `"claude-sonnet-5"`

          Efficient model for coding and agents

        - `"claude-fable-5"`

          Next generation of intelligence for the hardest knowledge work and coding problems

        - `"claude-opus-5"`

          Powerful intelligence for long-running agents and coding

        - `"claude-opus-4-8"`

          Powerful intelligence for long-running agents and coding

        - `"claude-opus-4-7"`

          Powerful intelligence for long-running agents and coding

        - `"claude-opus-4-6"`

          Powerful intelligence for long-running agents and coding

        - `"claude-sonnet-4-6"`

          Best combination of speed and intelligence

        - `"claude-haiku-4-5"`

        - `"claude-haiku-4-5-20251001"`

        - `"claude-opus-4-5"`

          **Deprecated**: Will reach end-of-life on January 22, 2027. Please migrate to claude-opus-5-5. Visit https://docs.anthropic.com/en/docs/resources/model-deprecations for more information.

          Powerful intelligence for long-running agents and coding

        - `"claude-opus-4-5-20251101"`

          **Deprecated**: Will reach end-of-life on January 22, 2027. Please migrate to claude-opus-5-5. Visit https://docs.anthropic.com/en/docs/resources/model-deprecations for more information.

          Powerful intelligence for long-running agents and coding

        - `string`

      - `effort: optional BetaManagedAgentsEffortLow or BetaManagedAgentsEffortMedium or BetaManagedAgentsEffortHigh or 2 more`

        How hard Claude works on each inference call. One of `low`, `medium`, `high`, `xhigh`, `max`. Always present; resolved to the per-model default at save time when not supplied.

        - `BetaManagedAgentsEffortLow object`

          Low effort. Favors latency over reasoning depth.

          - `type: "low"`

        - `BetaManagedAgentsEffortMedium object`

          Medium effort. Balances latency and reasoning depth.

          - `type: "medium"`

        - `BetaManagedAgentsEffortHigh object`

          High effort. Favors reasoning depth.

          - `type: "high"`

        - `BetaManagedAgentsEffortXHigh object`

          Extra-high effort. Not all models accept this level.

          - `type: "xhigh"`

        - `BetaManagedAgentsEffortMax object`

          Maximum effort. Favors reasoning depth over latency.

          - `type: "max"`

      - `inference_geo: optional string`

        Geographic region for model inference. When unset, requests fall through to the workspace's default_inference_geo.

      - `speed: optional "standard" or "fast"`

        Inference speed mode. `fast` provides significantly faster output token generation at premium pricing. Defaults to `standard`. Not all models support `fast`; invalid combinations are rejected at create time.

        - `"standard"`

        - `"fast"`

    - `multiagent: BetaManagedAgentsBedrockSessionMultiagent or null`

      Resolved multiagent orchestration configuration. Null when the agent is single-threaded.

      - `BetaManagedAgentsBedrockSessionMultiagentCoordinator object`

        Resolved coordinator topology with full agent definitions for each roster member.

        - `type: "coordinator"`

        - `agents: array of BetaManagedAgentsBedrockSessionRosterEntry`

          Full `agent` definitions the coordinator may spawn as session threads.

          - `BetaManagedAgentsBedrockSessionThreadAgent object`

            Resolved `agent` definition for a single `session_thread` on Amazon Bedrock. Snapshot of the agent at thread creation time. The multiagent roster is not repeated here; read it from the session's `agent`.

            - `type: "agent"`

            - `id: string`

              Unique identifier of the agent.

            - `description: string or null`

              Description of what the agent does. Null if unset.

            - `mcp_servers: array of BetaManagedAgentsGatewayMCPServer`

              MCP servers the agent connects to.

              - `BetaManagedAgentsAWSAgentCoreGatewayMCPServer object`

                MCP server connection through an Amazon Bedrock AgentCore gateway as returned in API responses.

            - `model: BetaManagedAgentsModelConfig`

              Model the agent uses.

            - `name: string`

              Human-readable name of the agent.

            - `skills: array of BetaManagedAgentsSandboxSkill`

              Folders of skills available to the agent, with `{session_id}` filled in.

              - `BetaManagedAgentsSandboxPathSkill object`

                A folder in the session's sandbox that contains skills, as returned in API responses.

                - `type: "sandbox_path"`

                - `path: string`

                  Absolute path of the folder.

              - `BetaManagedAgentsS3MountSkill object`

                An S3 folder that contains skills, as returned in API responses.

                - `type: "s3_mount"`

                - `mount_path: string`

                  Where the folder is mounted in the sandbox.

                - `region: string`

                  AWS Region of the bucket.

                - `s3_uri: string`

                  The S3 folder, with exactly one trailing `/`. `{session_id}` is returned as written.

            - `system: string or null`

              System prompt. Null if unset.

            - `tools: array of BetaManagedAgentsBedrockAgentTool`

              Tool configurations available to the agent.

              - `BetaManagedAgentsAgentToolset20260401 object`

                - `type: "agent_toolset_20260401"`

                - `configs: array of BetaManagedAgentsAgentToolConfig`

                  - `BetaManagedAgentsBashToolConfig object`

                    Configuration for the bash tool.

                    - `type: "bash"`

                    - `enabled: boolean`

                    - `name: "bash"`

                    - `permission_policy: BetaManagedAgentsAlwaysAllowPolicy or BetaManagedAgentsAlwaysAskPolicy or BetaManagedAgentsAutoPolicy`

                      Permission policy for tool execution.

                      - `BetaManagedAgentsAlwaysAllowPolicy object`

                        Tool calls are automatically approved without user confirmation.

                        - `type: "always_allow"`

                      - `BetaManagedAgentsAlwaysAskPolicy object`

                        Tool calls require user confirmation before execution.

                        - `type: "always_ask"`

                      - `BetaManagedAgentsAutoPolicy object`

                        The server decides each tool call individually: it judges, from the tool, its input, and the session content so far, whether the call is safe to execute or high-risk, and evaluates it to allow when judged safe and to deny when judged high-risk. A call the server cannot reach a judgement on evaluates to ask, or for some causes to deny, for example when the organization is out of credits or has reached a spend limit.

                        - `type: "auto"`

                  - `BetaManagedAgentsEditToolConfig object`

                    Configuration for the edit tool.

                    - `type: "edit"`

                    - `enabled: boolean`

                    - `name: "edit"`

                    - `permission_policy: BetaManagedAgentsAlwaysAllowPolicy or BetaManagedAgentsAlwaysAskPolicy or BetaManagedAgentsAutoPolicy`

                      Permission policy for tool execution.

                      - `BetaManagedAgentsAlwaysAllowPolicy object`

                        Tool calls are automatically approved without user confirmation.

                      - `BetaManagedAgentsAlwaysAskPolicy object`

                        Tool calls require user confirmation before execution.

                      - `BetaManagedAgentsAutoPolicy object`

                        The server decides each tool call individually: it judges, from the tool, its input, and the session content so far, whether the call is safe to execute or high-risk, and evaluates it to allow when judged safe and to deny when judged high-risk. A call the server cannot reach a judgement on evaluates to ask, or for some causes to deny, for example when the organization is out of credits or has reached a spend limit.

                  - `BetaManagedAgentsReadToolConfig object`

                    Configuration for the read tool.

                    - `type: "read"`

                    - `enabled: boolean`

                    - `name: "read"`

                    - `permission_policy: BetaManagedAgentsAlwaysAllowPolicy or BetaManagedAgentsAlwaysAskPolicy or BetaManagedAgentsAutoPolicy`

                      Permission policy for tool execution.

                      - `BetaManagedAgentsAlwaysAllowPolicy object`

                        Tool calls are automatically approved without user confirmation.

                      - `BetaManagedAgentsAlwaysAskPolicy object`

                        Tool calls require user confirmation before execution.

                      - `BetaManagedAgentsAutoPolicy object`

                        The server decides each tool call individually: it judges, from the tool, its input, and the session content so far, whether the call is safe to execute or high-risk, and evaluates it to allow when judged safe and to deny when judged high-risk. A call the server cannot reach a judgement on evaluates to ask, or for some causes to deny, for example when the organization is out of credits or has reached a spend limit.

                  - `BetaManagedAgentsWriteToolConfig object`

                    Configuration for the write tool.

                    - `type: "write"`

                    - `enabled: boolean`

                    - `name: "write"`

                    - `permission_policy: BetaManagedAgentsAlwaysAllowPolicy or BetaManagedAgentsAlwaysAskPolicy or BetaManagedAgentsAutoPolicy`

                      Permission policy for tool execution.

                      - `BetaManagedAgentsAlwaysAllowPolicy object`

                        Tool calls are automatically approved without user confirmation.

                      - `BetaManagedAgentsAlwaysAskPolicy object`

                        Tool calls require user confirmation before execution.

                      - `BetaManagedAgentsAutoPolicy object`

                        The server decides each tool call individually: it judges, from the tool, its input, and the session content so far, whether the call is safe to execute or high-risk, and evaluates it to allow when judged safe and to deny when judged high-risk. A call the server cannot reach a judgement on evaluates to ask, or for some causes to deny, for example when the organization is out of credits or has reached a spend limit.

                  - `BetaManagedAgentsGlobToolConfig object`

                    Configuration for the glob tool.

                    - `type: "glob"`

                    - `enabled: boolean`

                    - `name: "glob"`

                    - `permission_policy: BetaManagedAgentsAlwaysAllowPolicy or BetaManagedAgentsAlwaysAskPolicy or BetaManagedAgentsAutoPolicy`

                      Permission policy for tool execution.

                      - `BetaManagedAgentsAlwaysAllowPolicy object`

                        Tool calls are automatically approved without user confirmation.

                      - `BetaManagedAgentsAlwaysAskPolicy object`

                        Tool calls require user confirmation before execution.

                      - `BetaManagedAgentsAutoPolicy object`

                        The server decides each tool call individually: it judges, from the tool, its input, and the session content so far, whether the call is safe to execute or high-risk, and evaluates it to allow when judged safe and to deny when judged high-risk. A call the server cannot reach a judgement on evaluates to ask, or for some causes to deny, for example when the organization is out of credits or has reached a spend limit.

                  - `BetaManagedAgentsGrepToolConfig object`

                    Configuration for the grep tool.

                    - `type: "grep"`

                    - `enabled: boolean`

                    - `name: "grep"`

                    - `permission_policy: BetaManagedAgentsAlwaysAllowPolicy or BetaManagedAgentsAlwaysAskPolicy or BetaManagedAgentsAutoPolicy`

                      Permission policy for tool execution.

                      - `BetaManagedAgentsAlwaysAllowPolicy object`

                        Tool calls are automatically approved without user confirmation.

                      - `BetaManagedAgentsAlwaysAskPolicy object`

                        Tool calls require user confirmation before execution.

                      - `BetaManagedAgentsAutoPolicy object`

                        The server decides each tool call individually: it judges, from the tool, its input, and the session content so far, whether the call is safe to execute or high-risk, and evaluates it to allow when judged safe and to deny when judged high-risk. A call the server cannot reach a judgement on evaluates to ask, or for some causes to deny, for example when the organization is out of credits or has reached a spend limit.

                  - `BetaManagedAgentsWebFetchToolConfig object`

                    Configuration for the web_fetch tool.

                    - `type: "web_fetch"`

                    - `enabled: boolean`

                    - `name: "web_fetch"`

                    - `permission_policy: BetaManagedAgentsAlwaysAllowPolicy or BetaManagedAgentsAlwaysAskPolicy or BetaManagedAgentsAutoPolicy`

                      Permission policy for tool execution.

                      - `BetaManagedAgentsAlwaysAllowPolicy object`

                        Tool calls are automatically approved without user confirmation.

                      - `BetaManagedAgentsAlwaysAskPolicy object`

                        Tool calls require user confirmation before execution.

                      - `BetaManagedAgentsAutoPolicy object`

                        The server decides each tool call individually: it judges, from the tool, its input, and the session content so far, whether the call is safe to execute or high-risk, and evaluates it to allow when judged safe and to deny when judged high-risk. A call the server cannot reach a judgement on evaluates to ask, or for some causes to deny, for example when the organization is out of credits or has reached a spend limit.

                    - `url_sources: BetaManagedAgentsWebFetchURLSources or null`

                      Which sources contribute URLs the tool may fetch, always in the object form. Null when not set, which allows every source.

                      - `client_tool_results: BetaManagedAgentsWebFetchURLSourceToolFilter or null`

                        Which custom tools' results contribute URLs that may be fetched. Null when not set, which allows every custom tool's results.

                        - `BetaManagedAgentsWebFetchURLSourceAll object`

                          Every URL from this source may be fetched. This is the default.

                          - `type: "all"`

                        - `BetaManagedAgentsWebFetchURLSourceNone object`

                          This source contributes no URLs that may be fetched.

                          - `type: "none"`

                        - `BetaManagedAgentsWebFetchURLSourceOnly object`

                          Only the named tools' results contribute URLs that may be fetched.

                          - `type: "only"`

                          - `tools: array of BetaManagedAgentsWebFetchURLSourceToolReference`

                            The tools whose results contribute. Between 1 and 128 entries, each with a different name. An empty list is rejected; use "none" to allow no tool's results.

                            - `type: "tool_reference"`

                              Must be "tool_reference".

                            - `name: string`

                              Name of the tool. Compared exactly, so upper and lower case letters are different.

                              minLength: 1, maxLength: 128

                        - `BetaManagedAgentsWebFetchURLSourceExcept object`

                          Every tool's results contribute URLs that may be fetched, except the named tools' results.

                          - `type: "except"`

                          - `tools: array of BetaManagedAgentsWebFetchURLSourceToolReference`

                            The tools whose results do not contribute. Between 1 and 128 entries, each with a different name. An empty list is rejected; use "all" to leave out no tool's results.

                            - `type: "tool_reference"`

                              Must be "tool_reference".

                            - `name: string`

                              Name of the tool. Compared exactly, so upper and lower case letters are different.

                              minLength: 1, maxLength: 128

                      - `server_tool_results: BetaManagedAgentsWebFetchURLSourceToolFilter or null`

                        Which of the web_search and web_fetch tools' results contribute URLs that may be fetched. Null when not set, which allows both.

                      - `user_input: BetaManagedAgentsWebFetchURLSourceUserInput or null`

                        Whether URLs in the text of user messages may be fetched. Null when not set, which allows them.

                        - `BetaManagedAgentsWebFetchURLSourceAll object`

                          Every URL from this source may be fetched. This is the default.

                        - `BetaManagedAgentsWebFetchURLSourceNone object`

                          This source contributes no URLs that may be fetched.

                    - `allowed_domains: optional array of string`

                    - `blocked_domains: optional array of string`

                    - `max_content_tokens: optional number or null`

                      format: int32

                  - `BetaManagedAgentsWebSearchToolConfig object`

                    Configuration for the web_search tool.

                    - `type: "web_search"`

                    - `enabled: boolean`

                    - `name: "web_search"`

                    - `permission_policy: BetaManagedAgentsAlwaysAllowPolicy or BetaManagedAgentsAlwaysAskPolicy or BetaManagedAgentsAutoPolicy`

                      Permission policy for tool execution.

                      - `BetaManagedAgentsAlwaysAllowPolicy object`

                        Tool calls are automatically approved without user confirmation.

                      - `BetaManagedAgentsAlwaysAskPolicy object`

                        Tool calls require user confirmation before execution.

                      - `BetaManagedAgentsAutoPolicy object`

                        The server decides each tool call individually: it judges, from the tool, its input, and the session content so far, whether the call is safe to execute or high-risk, and evaluates it to allow when judged safe and to deny when judged high-risk. A call the server cannot reach a judgement on evaluates to ask, or for some causes to deny, for example when the organization is out of credits or has reached a spend limit.

                    - `allowed_domains: optional array of string`

                    - `blocked_domains: optional array of string`

                    - `user_location: optional BetaManagedAgentsUserLocation or null`

                      Approximate user location for search result localization.

                      - `type: "approximate"`

                        Location precision. Only "approximate" is supported.

                      - `city: optional string or null`

                        City name.

                        minLength: 1, maxLength: 255

                      - `country: optional string or null`

                        Two-letter ISO 3166-1 country code, uppercase.

                        pattern: ^[A-Z]{2}$

                      - `region: optional string or null`

                        Region or state name.

                        minLength: 1, maxLength: 255

                      - `timezone: optional string or null`

                        IANA timezone identifier, e.g. "America/Los_Angeles".

                        minLength: 1, maxLength: 255

                - `default_config: BetaManagedAgentsAgentToolsetDefaultConfig`

                  Resolved default configuration for agent tools.

                  - `enabled: boolean`

                  - `permission_policy: BetaManagedAgentsAlwaysAllowPolicy or BetaManagedAgentsAlwaysAskPolicy or BetaManagedAgentsAutoPolicy`

                    Permission policy for tool execution.

                    - `BetaManagedAgentsAlwaysAllowPolicy object`

                      Tool calls are automatically approved without user confirmation.

                    - `BetaManagedAgentsAlwaysAskPolicy object`

                      Tool calls require user confirmation before execution.

                    - `BetaManagedAgentsAutoPolicy object`

                      The server decides each tool call individually: it judges, from the tool, its input, and the session content so far, whether the call is safe to execute or high-risk, and evaluates it to allow when judged safe and to deny when judged high-risk. A call the server cannot reach a judgement on evaluates to ask, or for some causes to deny, for example when the organization is out of credits or has reached a spend limit.

              - `BetaManagedAgentsMCPToolset object`

                - `type: "mcp_toolset"`

                - `configs: array of BetaManagedAgentsMCPToolConfig`

                  - `enabled: boolean`

                  - `name: string`

                  - `permission_policy: BetaManagedAgentsAlwaysAllowPolicy or BetaManagedAgentsAlwaysAskPolicy or BetaManagedAgentsAutoPolicy`

                    Permission policy for tool execution.

                    - `BetaManagedAgentsAlwaysAllowPolicy object`

                      Tool calls are automatically approved without user confirmation.

                    - `BetaManagedAgentsAlwaysAskPolicy object`

                      Tool calls require user confirmation before execution.

                    - `BetaManagedAgentsAutoPolicy object`

                      The server decides each tool call individually: it judges, from the tool, its input, and the session content so far, whether the call is safe to execute or high-risk, and evaluates it to allow when judged safe and to deny when judged high-risk. A call the server cannot reach a judgement on evaluates to ask, or for some causes to deny, for example when the organization is out of credits or has reached a spend limit.

                - `default_config: BetaManagedAgentsMCPToolsetDefaultConfig`

                  Resolved default configuration for all tools from an MCP server.

                  - `enabled: boolean`

                  - `permission_policy: BetaManagedAgentsAlwaysAllowPolicy or BetaManagedAgentsAlwaysAskPolicy or BetaManagedAgentsAutoPolicy`

                    Permission policy for tool execution.

                    - `BetaManagedAgentsAlwaysAllowPolicy object`

                      Tool calls are automatically approved without user confirmation.

                    - `BetaManagedAgentsAlwaysAskPolicy object`

                      Tool calls require user confirmation before execution.

                    - `BetaManagedAgentsAutoPolicy object`

                      The server decides each tool call individually: it judges, from the tool, its input, and the session content so far, whether the call is safe to execute or high-risk, and evaluates it to allow when judged safe and to deny when judged high-risk. A call the server cannot reach a judgement on evaluates to ask, or for some causes to deny, for example when the organization is out of credits or has reached a spend limit.

                - `mcp_server_name: string`

              - `BetaManagedAgentsCustomTool object`

                A custom tool as returned in API responses.

                - `type: "custom"`

                - `description: string`

                - `input_schema: BetaManagedAgentsCustomToolInputSchema`

                  JSON Schema for custom tool input parameters.

                  - `type: "object"`

                  - `properties: optional map[unknown] or null`

                  - `required: optional array of string or null`

                - `name: string`

                - `permission_policy: optional BetaManagedAgentsAlwaysAllowPolicy or BetaManagedAgentsAlwaysAskPolicy or BetaManagedAgentsAutoPolicy`

                  Permission policy for this tool. Can be absent when none was set, which means always_allow.

                  - `BetaManagedAgentsAlwaysAllowPolicy object`

                    Tool calls are automatically approved without user confirmation.

                  - `BetaManagedAgentsAlwaysAskPolicy object`

                    Tool calls require user confirmation before execution.

                  - `BetaManagedAgentsAutoPolicy object`

                    The server decides each tool call individually: it judges, from the tool, its input, and the session content so far, whether the call is safe to execute or high-risk, and evaluates it to allow when judged safe and to deny when judged high-risk. A call the server cannot reach a judgement on evaluates to ask, or for some causes to deny, for example when the organization is out of credits or has reached a spend limit.

              - `BetaManagedAgentsMemoryToolset20261030 object`

                The memory toolset of an agent, with every default filled in.

                - `type: "memory_toolset_20261030"`

                - `configs: array of BetaManagedAgentsMemoryToolConfig`

                  The entries the request sent, in its order. Empty if it sent none.

                  - `type: BetaManagedAgentsMemoryToolName`

                    The same value as `name`.

                    - `"memory_list"`

                    - `"memory_read"`

                    - `"memory_search"`

                    - `"memory_write"`

                    - `"memory_str_replace"`

                    - `"memory_append"`

                    - `"memory_delete"`

                  - `enabled: boolean`

                  - `name: BetaManagedAgentsMemoryToolName`

                    Memory tool identifier. `memory_list`, `memory_read` and `memory_search` read. `memory_write`, `memory_str_replace`, `memory_append` and `memory_delete` write.

                  - `permission_policy: BetaManagedAgentsAlwaysAllowPolicy or BetaManagedAgentsAlwaysAskPolicy or BetaManagedAgentsAutoPolicy`

                    Permission policy for tool execution.

                    - `BetaManagedAgentsAlwaysAllowPolicy object`

                      Tool calls are automatically approved without user confirmation.

                    - `BetaManagedAgentsAlwaysAskPolicy object`

                      Tool calls require user confirmation before execution.

                    - `BetaManagedAgentsAutoPolicy object`

                      The server decides each tool call individually: it judges, from the tool, its input, and the session content so far, whether the call is safe to execute or high-risk, and evaluates it to allow when judged safe and to deny when judged high-risk. A call the server cannot reach a judgement on evaluates to ask, or for some causes to deny, for example when the organization is out of credits or has reached a spend limit.

                - `default_config: BetaManagedAgentsAgentToolsetDefaultConfig`

                  Resolved default configuration for agent tools.

            - `version: number`

              Version of the agent the snapshot was taken from.

              format: int32

    - `name: string`

      Human-readable name of the agent.

    - `skills: array of BetaManagedAgentsSandboxSkill`

      Folders of skills available to the agent, with `{session_id}` filled in.

      - `BetaManagedAgentsSandboxPathSkill object`

        A folder in the session's sandbox that contains skills, as returned in API responses.

      - `BetaManagedAgentsS3MountSkill object`

        An S3 folder that contains skills, as returned in API responses.

    - `system: string or null`

      System prompt. Null if unset.

    - `tools: array of BetaManagedAgentsBedrockAgentTool`

      Tool configurations available to the agent.

      - `BetaManagedAgentsAgentToolset20260401 object`

      - `BetaManagedAgentsMCPToolset object`

      - `BetaManagedAgentsCustomTool object`

        A custom tool as returned in API responses.

      - `BetaManagedAgentsMemoryToolset20261030 object`

        The memory toolset of an agent, with every default filled in.

    - `version: number`

      Version of the agent the session was created from.

      format: int32

  - `archived_at: string or null`

    When the session was archived. Null if not archived.

    format: date-time

  - `budget: BetaManagedAgentsBudgetLimit or null`

    The session's enforced spend ceiling, or null when no budget is set. The field can also be absent: read that as no budget.

    - `type: "limit"`

    - `max_list_cost: BetaMonetaryAmount`

      Maximum list cost the session may accrue. List price is used regardless of any negotiated discount, so the cap fires at or before the actual charge.

      - `amount: string`

        Amount in minor units of the currency, as an integer decimal string with no leading zeros: "2500" is $25.00 and "50" is fifty cents. A string rather than a number so no float rounding is ever applied.

        maxLength: 19, pattern: ^(0|[1-9]\d*)$

      - `currency: BetaCurrency`

        Uppercase ISO-4217 currency code. `USD` is the only currency currently supported; the accepted set is closed and grows only when a new currency is priced.

  - `created_at: string`

    When the session was created.

    format: date-time

  - `created_by: BetaManagedAgentsCallerIdentity or null`

    The caller that created the session. Null when no creator was recorded.

    - `BetaManagedAgentsPersonActor object`

      A person who signed in through an identity provider.

      - `type: "person_actor"`

      - `issuer: string`

        The person's identity provider.

        maxLength: 512

      - `subject: string`

        The person's subject at that identity provider.

        maxLength: 1024

    - `BetaManagedAgentsRoleActor object`

      An IAM role.

      - `type: "role_actor"`

      - `arn: string`

        The IAM role's ARN.

        maxLength: 768

      - `role_id: string`

        The IAM role's unique ID.

        maxLength: 128

    - `BetaManagedAgentsIAMUserActor object`

      An IAM user.

      - `type: "iam_user_actor"`

      - `arn: string`

        The IAM user's ARN at the time of the request. Renaming the user changes its ARN and not its ID.

        maxLength: 768

      - `iam_user_id: string`

        The IAM user's unique ID.

        maxLength: 128

    - `BetaManagedAgentsRootUserActor object`

      The root user of an AWS account.

      - `type: "root_user_actor"`

      - `arn: string`

        The root user's ARN.

        maxLength: 768

  - `environment_id: string`

    ARN of the sandbox where the session's built-in tools run.

  - `metadata: map[string]`

    Arbitrary key-value metadata.

  - `outcome_evaluations: array of BetaManagedAgentsOutcomeEvaluationResource`

    Per-outcome evaluation state. Amazon Bedrock does not support outcomes, so the list is empty unless the session already holds one.

    - `type: "outcome_evaluation"`

    - `completed_at: string or null`

      When the outcome reached a terminal result. Null while `pending`/`running`/`evaluating`.

      format: date-time

    - `description: string`

      What the agent should produce.

    - `explanation: string or null`

      Grader's verdict text from the most recent evaluation. For `satisfied`, explains why criteria are met; for `needs_revision` (intermediate), what's missing; for `failed`, why unrecoverable.

    - `iteration: number`

      0-indexed revision cycle the outcome is currently on.

      format: int32

    - `outcome_id: string`

      Server-generated outc_ ID for this outcome.

    - `result: string`

      Current evaluation state. `pending` before the agent begins work; `running` while producing or revising; `evaluating` while the grader scores; `satisfied`/`max_iterations_reached`/`failed`/`interrupted` are terminal.

  - `resource_arn: string or null`

    ARN of the session itself, not of an IAM role. It never changes. Null for a session that was created without one.

    maxLength: 512

  - `resources: array of BetaManagedAgentsBedrockSessionResource`

    Resources of the session's sandbox. They cannot be changed after the session is created.

    - `BetaManagedAgentsBedrockMemoryStoreResource object`

      A memory store attached to an agent session on Amazon Bedrock. `name` and `description` are copied from the memory store when the session is created.

      - `type: "memory_store"`

      - `id: string`

        Unique identifier of the resource.

        pattern: ^sesrsc_(local_)?01[1-9A-HJ-NP-Za-km-z]{22}$

      - `access: "read_write" or "read_only"`

        Access mode for the store. `read_write` if the request didn't set it.

        - `"read_write"`

        - `"read_only"`

      - `created_at: string`

        When the resource was created.

        format: date-time

      - `description: string`

        Description of the memory store when the session was created. Empty string when the store has none.

      - `instructions: string or null`

        Per-attachment guidance for the agent on how to use this store. Null if unset.

      - `memory_store_id: string`

        ID of the attached memory store (`memstore_...`).

      - `name: string`

        Display name of the memory store when the session was created.

      - `updated_at: string`

        When the resource was last updated.

        format: date-time

    - `BetaManagedAgentsS3MountResource object`

      An S3 folder mounted into the session's sandbox.

      - `type: "s3_mount"`

      - `id: string`

        Unique identifier of the resource.

        pattern: ^sesrsc_(local_)?01[1-9A-HJ-NP-Za-km-z]{22}$

      - `created_at: string`

        When the resource was created.

        format: date-time

      - `description: string or null`

        What the folder holds. Null if unset.

      - `instructions: string or null`

        How the agent should use the folder. Null if unset.

      - `is_output: boolean`

        Whether the agent writes finished work here.

      - `mount_as: "read_write" or "read_only"`

        The mode the folder is mounted in each time the sandbox starts, as set when the session was created. It does not report the folder's current mode.

        - `"read_write"`

        - `"read_only"`

      - `mount_path: string`

        Where the folder is mounted in the sandbox.

      - `region: string`

        AWS Region of the bucket.

      - `s3_uri: string`

        The S3 folder, with `{session_id}` filled in and exactly one trailing `/`.

      - `updated_at: string`

        When the resource was last updated.

        format: date-time

    - `BetaManagedAgentsS3ObjectResource object`

      One S3 object copied into the session's sandbox.

      - `type: "s3_object"`

      - `id: string`

        Unique identifier of the resource.

        pattern: ^sesrsc_(local_)?01[1-9A-HJ-NP-Za-km-z]{22}$

      - `created_at: string`

        When the resource was created.

        format: date-time

      - `description: string or null`

        What the file holds. Null if unset.

      - `instructions: string or null`

        How the agent should use the file. Null if unset.

      - `mount_path: string`

        Full path of the copied file in the sandbox.

      - `region: string`

        AWS Region of the bucket.

      - `s3_uri: string`

        The S3 object, with `{session_id}` filled in.

      - `updated_at: string`

        When the resource was last updated.

        format: date-time

    - `BetaManagedAgentsSandboxPathResource object`

      A folder or file that the session's sandbox already holds.

      - `type: "sandbox_path"`

      - `id: string`

        Unique identifier of the resource.

        pattern: ^sesrsc_(local_)?01[1-9A-HJ-NP-Za-km-z]{22}$

      - `created_at: string`

        When the resource was created.

        format: date-time

      - `description: string or null`

        What the path holds. Null if unset.

      - `instructions: string or null`

        How the agent should use the path. Null if unset.

      - `is_output: boolean`

        Whether the agent writes finished work here.

      - `path: string`

        Absolute path of the folder or file.

      - `updated_at: string`

        When the resource was last updated.

        format: date-time

  - `stats: BetaManagedAgentsSessionStats`

    Timing statistics for the session.

    - `active_seconds: optional number`

      Cumulative time in seconds the session spent in `running` status. Excludes idle time.

      format: double

    - `duration_seconds: optional number`

      Elapsed time since session creation in seconds. For terminated sessions, frozen at the final update.

      format: double

  - `status: "rescheduling" or "running" or "idle" or "terminated"`

    Current status of the session.

    - `"rescheduling"`

      Transient error occurred, retrying automatically.

    - `"running"`

      Agent is actively executing.

    - `"idle"`

      Agent is waiting for input, including user messages or tool confirmations. Sessions start in idle.

    - `"terminated"`

      Session has ended, either due to an error or completion.

  - `title: string or null`

    Human-readable session title. Null until set.

  - `updated_at: string`

    When the session was last updated.

    format: date-time

  - `usage: BetaManagedAgentsSessionUsage`

    Cumulative token usage for the session.

    - `active_seconds: optional number`

      Cumulative time in seconds during which the session had at least one thread in running status. Overlapping activity from concurrent threads is counted once, unlike `stats.active_seconds`, which sums each thread's own active time. This is the duration the session's runtime cost is priced on.

      format: double

    - `cache_creation: optional BetaManagedAgentsCacheCreationUsage`

      Tokens used to create prompt cache entries, broken down by cache TTL.

      - `ephemeral_1h_input_tokens: optional number`

        Tokens used to create 1-hour ephemeral cache entries.

        format: int64

      - `ephemeral_5m_input_tokens: optional number`

        Tokens used to create 5-minute ephemeral cache entries.

        format: int64

    - `cache_read_input_tokens: optional number`

      Total tokens read from prompt cache.

      format: int64

    - `input_tokens: optional number`

      Total input tokens consumed across all turns.

      format: int64

    - `list_cost: optional BetaMonetaryAmount or null`

      Cumulative list cost of the session across all turns, priced at public list rates. Absent until cost tracking is available for the session.

    - `output_tokens: optional number`

      Total output tokens generated across all turns.

      format: int64

    - `server_tool_use: optional BetaManagedAgentsServerToolUsage or null`

      Cumulative server-executed tool usage across all turns. Absent until server-tool tracking is available for the session.

      - `web_fetch_requests: optional number`

        Number of server-executed web fetch requests.

        format: int32

      - `web_search_requests: optional number`

        Number of server-executed web search requests.

        format: int32

  - `working_directory: string`

    Absolute path in the sandbox where the session's built-in tools start.

  - `execution_identity: optional BetaManagedAgentsBedrockExecutionIdentity or null`

    The IAM role that the session runs as, as an object: `{"type": "aws_role", "role_arn": "<role ARN>"}`. The role is set when the session is created and does not change. It is not the execution role of the sandbox that `environment_id` names. This field is null only for a session that was stored with no role, which no request can create.

    - `BetaManagedAgentsAWSRoleExecutionIdentity object`

      An AWS IAM role principal as returned in API responses.

      - `type: "aws_role"`

      - `role_arn: string`

        The IAM role's ARN.

## Example

```bash
curl https://bedrock.$AWS_REGION.amazonaws.com/anthropic/v1/sessions/$SESSION_ID/archive \
    -X POST \
    -H 'anthropic-version: 2026-10-21' \
    -H 'anthropic-beta: managed-agents-2026-04-01' \
    --aws-sigv4 "aws:amz:$AWS_REGION:bedrock" \
    --user "$AWS_ACCESS_KEY_ID:$AWS_SECRET_ACCESS_KEY" \
    -H "x-amz-security-token: $AWS_SESSION_TOKEN"
```

### Response (200)

```json
{
  "id": "sesn_011CZkZAtmR3yMPDzynEDxu7",
  "agent": {
    "id": "agent_011CZkYpogX7uDKUyvBTophP",
    "description": "A general-purpose starter agent.",
    "mcp_servers": [],
    "model": {
      "id": "us.anthropic.claude-sonnet-5-5",
      "effort": {
        "type": "low"
      },
      "inference_geo": "inference_geo",
      "speed": "standard"
    },
    "multiagent": null,
    "name": "My First Agent",
    "skills": [
      {
        "path": "/opt/company-skills",
        "type": "sandbox_path"
      }
    ],
    "system": "You are a general-purpose agent that can research, write code, run commands, and use connected tools to complete the user's task end to end.",
    "tools": [
      {
        "configs": [],
        "default_config": {
          "enabled": true,
          "permission_policy": {
            "type": "always_ask"
          }
        },
        "type": "agent_toolset_20260401"
      }
    ],
    "type": "agent",
    "version": 1
  },
  "archived_at": null,
  "budget": null,
  "created_at": "2026-03-15T10:00:00Z",
  "created_by": {
    "arn": "arn:aws:iam::111122223333:role/ExampleRole",
    "role_id": "AROAEXAMPLEID",
    "type": "role_actor"
  },
  "environment_id": "arn:aws:bedrock-agentcore:us-east-1:111122223333:runtime/example-sandbox-a1b2c3d4e5",
  "metadata": {
    "foo": "bar"
  },
  "outcome_evaluations": [],
  "resource_arn": null,
  "resources": [
    {
      "id": "sesrsc_011CZkZB2nPq8yVxKdE4wQ1b",
      "created_at": "2026-03-15T10:00:00Z",
      "description": "The finished claim report",
      "instructions": null,
      "is_output": true,
      "mount_as": "read_write",
      "mount_path": "/mnt/outputs",
      "region": "us-east-1",
      "s3_uri": "s3://acme-agents/outputs/sesn_011CZkZAtmR3yMPDzynEDxu7/",
      "type": "s3_mount",
      "updated_at": "2026-03-15T10:00:00Z"
    }
  ],
  "stats": {
    "active_seconds": 0,
    "duration_seconds": 0
  },
  "status": "idle",
  "title": "Claim 2291",
  "type": "session",
  "updated_at": "2026-03-15T10:00:00Z",
  "usage": {
    "active_seconds": 0,
    "cache_creation": {
      "ephemeral_1h_input_tokens": 0,
      "ephemeral_5m_input_tokens": 0
    },
    "cache_read_input_tokens": 0,
    "input_tokens": 0,
    "list_cost": {
      "amount": "2500",
      "currency": "USD"
    },
    "output_tokens": 0,
    "server_tool_use": {
      "web_fetch_requests": 0,
      "web_search_requests": 3
    }
  },
  "working_directory": "/mnt/workspace",
  "execution_identity": {
    "role_arn": "arn:aws:iam::111122223333:role/ExampleRole",
    "type": "aws_role"
  }
}
```