---
title: Archive Session
url: https://platform.claude.com/docs/en/api/beta/sessions/archive
---

# Archive Session

See the [Amazon Bedrock version](/docs/en/api/http/beta/bedrock/sessions/archive.md) of this page.

**POST** `/v1/sessions/{session_id}/archive`

Archive Session

## Path parameters

- `session_id: string`

## Headers

- `"anthropic-version": optional string`

  The version of the Claude API you want to use.

  Read more about versioning and our version history [here](https://platform.claude.com/docs/en/api/versioning?sdk=http).

- `"anthropic-beta": optional array of AnthropicBeta`

  This endpoint is in beta: requests must send `managed-agents-2026-04-01` in this header.

  - `string`

  - `"computer-use-2024-10-22"`

  - `"computer-use-2025-01-24"`

  - `"output-128k-2025-02-19"`

  - `"mcp-client-2025-04-04"`

  - `"mcp-client-2025-11-20"`

  - `"dev-full-thinking-2025-05-14"`

  - `"interleaved-thinking-2025-05-14"`

  - `"code-execution-2025-05-22"`

  - `"context-1m-2025-08-07"`

  - `"context-management-2025-06-27"`

  - `"model-context-window-exceeded-2025-08-26"`

  - `"fast-mode-2026-02-01"`

  - `"output-300k-2026-03-24"`

  - `"user-profiles-2026-03-24"`

  - `"user-profiles-2026-08-18"`

  - `"user-profiles-2026-09-04"`

  - `"advisor-tool-2026-03-01"`

  - `"managed-agents-2026-04-01"`

  - `"dreaming-2026-04-21"`

  - `"thinking-token-count-2026-05-13"`

  - `"server-side-fallback-2026-06-01"`

  - `"server-side-fallback-2026-07-01"`

  - `"fallback-credit-2026-06-01"`

  - `"fallback-credit-2026-07-01"`

  - `"agent-memory-2026-07-22"`

  - `"mid-conversation-tool-changes-2026-07-01"`

  - `"compact-2026-01-12"`

  - `"computer-use-2025-11-24"`

  - `"mcp-tunnels-2026-06-22"`

  - `"structured-outputs-2025-11-13"`

  - `"task-budgets-2026-03-13"`

  - `"thinking-display-updates-2026-08-18"`

  - `"mid-conversation-output-config-2026-07-01"`

  - `"thinking-binding-controls-2026-08-01"`

  - `"mid-conversation-system-clear-at-2026-08-21"`

  - `"compact-2026-09-04"`

  - `"inline-tools-2026-09-15"`

  - `"mcp-client-2026-09-15"`

  - `"ce-plugins-2026-09-01"`

  - `"spend-limit-reads-2026-09-26"`

  - `"telemetry-destinations-2026-08-11"`

  - `"webhooks-2026-10-07"`

  - `"admin-user-sign-out-2026-10-08"`

  - `"message-threads-2026-08-12"`

  - `"analytics-usage-cost-2026-08-24"`

  - `"experimental-claude-tag-2026-10-21"`

  - `"admin-ip-allowlist-2026-10-22"`

  - `"ce-claude-code-managed-settings-2026-10-06"`

  - `"ce-connectors-2026-09-16"`

  - `"ce-project-tags-2026-10-09"`

  - `"efs-2026-10-01"`

  - `"google-managed-data-controls-2026-09-01"`

  - `"mcp-client-2026-11-21"`

  - `"platform-efs-attestation-2026-11-05"`

  - `"resumption-2026-10-08"`

  - `"thinking-display-titles-2026-12-01"`

  - `"user-profiles-billing-2026-10-01"`

- `"anthropic-workspace-id": optional string`

  Optional header to select the Workspace for this request. The value is a Workspace ID (for example, `wrkspc_011CZkZaBF1tNoB5wlCeusgy`).

  Only needed for credentials that can act on more than one Workspace. A credential that belongs to a specific Workspace may omit it; if sent, it must match that Workspace.

## Returns

- `BetaManagedAgentsSession object`

  A Managed Agents `session`.

  - `type: "session"`

  - `id: string`

  - `agent: BetaManagedAgentsSessionAgent`

    Resolved `agent` definition for a `session`. Snapshot of the `agent` at `session` creation time.

    - `type: "agent"`

    - `id: string`

    - `description: string or null`

    - `execution_identity: BetaManagedAgentsExecutionIdentity`

      Execution principal snapshotted from the agent at session creation. Always present; `{"type": "service_account"}` when runs carry no customer-named principal.

      - `BetaManagedAgentsAWSRoleExecutionIdentity object`

        An AWS IAM role principal as returned in API responses.

        - `type: "aws_role"`

        - `role_arn: string`

          The IAM role's ARN.

      - `BetaManagedAgentsServiceAccountExecutionIdentity object`

        The Anthropic-managed service account as returned in API responses.

        - `type: "service_account"`

    - `mcp_servers: array of BetaManagedAgentsMCPServerURLDefinition`

      - `type: "url"`

      - `name: string`

      - `url: string`

    - `model: BetaManagedAgentsModelConfig`

      Model identifier and configuration.

      - `id: BetaManagedAgentsModel`

        The model that will power your agent.

        See [models](https://docs.anthropic.com/en/docs/models-overview) for additional details and options.

        - `"claude-opus-5-6"`

          Powerful intelligence for coding, knowledge work, and long-running agents

        - `"claude-sonnet-5-6"`

          Efficient model for coding and agents

        - `"claude-fable-5-2"`

          Built for the most ambitious work in coding, enterprise workflows, and the sciences

        - `"claude-haiku-5-5"`

          Fastest model for high-volume, real-time tasks

        - `"claude-sonnet-5-5"`

          Efficient model for coding and agents

        - `"claude-opus-5-5"`

          Powerful intelligence for coding, knowledge work, and long-running agents

        - `"claude-fable-5-1"`

          Frontier intelligence for ambitious tasks across coding, scientific discovery, and enterprise workflows

        - `"claude-sonnet-5"`

          Efficient model for coding and agents

        - `"claude-fable-5"`

          Next generation of intelligence for the hardest knowledge work and coding problems

        - `"claude-opus-5"`

          Powerful intelligence for long-running agents and coding

        - `"claude-opus-4-8"`

          Powerful intelligence for long-running agents and coding

        - `"claude-opus-4-7"`

          Powerful intelligence for long-running agents and coding

        - `"claude-opus-4-6"`

          Powerful intelligence for long-running agents and coding

        - `"claude-sonnet-4-6"`

          Best combination of speed and intelligence

        - `"claude-haiku-4-5"`

        - `"claude-haiku-4-5-20251001"`

        - `"claude-opus-4-5"`

          **Deprecated**: Will reach end-of-life on January 22, 2027. Please migrate to claude-opus-5-5. Visit https://docs.anthropic.com/en/docs/resources/model-deprecations for more information.

          Powerful intelligence for long-running agents and coding

        - `"claude-opus-4-5-20251101"`

          **Deprecated**: Will reach end-of-life on January 22, 2027. Please migrate to claude-opus-5-5. Visit https://docs.anthropic.com/en/docs/resources/model-deprecations for more information.

          Powerful intelligence for long-running agents and coding

        - `string`

      - `effort: optional BetaManagedAgentsEffortLow or BetaManagedAgentsEffortMedium or BetaManagedAgentsEffortHigh or 2 more`

        How hard Claude works on each inference call. One of `low`, `medium`, `high`, `xhigh`, `max`. Always present; resolved to the per-model default at save time when not supplied.

        - `BetaManagedAgentsEffortLow object`

          Low effort. Favors latency over reasoning depth.

          - `type: "low"`

        - `BetaManagedAgentsEffortMedium object`

          Medium effort. Balances latency and reasoning depth.

          - `type: "medium"`

        - `BetaManagedAgentsEffortHigh object`

          High effort. Favors reasoning depth.

          - `type: "high"`

        - `BetaManagedAgentsEffortXHigh object`

          Extra-high effort. Not all models accept this level.

          - `type: "xhigh"`

        - `BetaManagedAgentsEffortMax object`

          Maximum effort. Favors reasoning depth over latency.

          - `type: "max"`

      - `inference_geo: optional string`

        Geographic region for model inference. When unset, requests fall through to the workspace's default_inference_geo.

      - `speed: optional "standard" or "fast"`

        Inference speed mode. `fast` provides significantly faster output token generation at premium pricing. Defaults to `standard`. Not all models support `fast`; invalid combinations are rejected at create time.

        - `"standard"`

        - `"fast"`

    - `multiagent: BetaManagedAgentsSessionMultiagent or null`

      Resolved multiagent orchestration configuration. Null when the agent is single-threaded.

      - `BetaManagedAgentsSessionMultiagentCoordinator object`

        Resolved coordinator topology with full agent definitions for each roster member.

        - `type: "coordinator"`

        - `agents: array of BetaManagedAgentsSessionThreadAgent or BetaManagedAgentsAdvisor`

          Full `agent` definitions the coordinator may spawn as session threads.

          - `BetaManagedAgentsSessionThreadAgent object`

            Resolved `agent` definition for a single `session_thread`. Snapshot of the agent at thread creation time. The multiagent roster is not repeated here; read it from `Session.agent`.

            - `type: "agent"`

            - `id: string`

            - `description: string or null`

            - `execution_identity: BetaManagedAgentsExecutionIdentity`

              Execution principal snapshotted from the agent at session creation. Always present; `{"type": "service_account"}` when runs carry no customer-named principal.

            - `mcp_servers: array of BetaManagedAgentsMCPServerURLDefinition`

              - `type: "url"`

              - `name: string`

              - `url: string`

            - `model: BetaManagedAgentsModelConfig`

              Model identifier and configuration.

            - `name: string`

            - `skills: array of BetaManagedAgentsAnthropicSkill or BetaManagedAgentsCustomSkill`

              - `BetaManagedAgentsAnthropicSkill object`

                A resolved Anthropic-managed skill.

                - `type: "anthropic"`

                - `skill_id: string`

                - `version: string`

              - `BetaManagedAgentsCustomSkill object`

                A resolved user-created custom skill.

                - `type: "custom"`

                - `skill_id: string`

                - `version: string`

            - `system: string or null`

            - `tools: array of BetaManagedAgentsAgentToolset20260401 or BetaManagedAgentsMCPToolset or BetaManagedAgentsCustomTool`

              - `BetaManagedAgentsAgentToolset20260401 object`

                - `type: "agent_toolset_20260401"`

                - `configs: array of BetaManagedAgentsAgentToolConfig`

                  - `BetaManagedAgentsBashToolConfig object`

                    Configuration for the bash tool.

                    - `type: "bash"`

                    - `enabled: boolean`

                    - `name: "bash"`

                    - `permission_policy: BetaManagedAgentsAlwaysAllowPolicy or BetaManagedAgentsAlwaysAskPolicy or BetaManagedAgentsAutoPolicy`

                      Permission policy for tool execution.

                      - `BetaManagedAgentsAlwaysAllowPolicy object`

                        Tool calls are automatically approved without user confirmation.

                        - `type: "always_allow"`

                      - `BetaManagedAgentsAlwaysAskPolicy object`

                        Tool calls require user confirmation before execution.

                        - `type: "always_ask"`

                      - `BetaManagedAgentsAutoPolicy object`

                        The server decides each tool call individually: it judges, from the tool, its input, and the session content so far, whether the call is safe to execute or high-risk, and evaluates it to allow when judged safe and to deny when judged high-risk. A call the server cannot reach a judgement on evaluates to ask, or for some causes to deny, for example when the organization is out of credits or has reached a spend limit.

                        - `type: "auto"`

                  - `BetaManagedAgentsEditToolConfig object`

                    Configuration for the edit tool.

                    - `type: "edit"`

                    - `enabled: boolean`

                    - `name: "edit"`

                    - `permission_policy: BetaManagedAgentsAlwaysAllowPolicy or BetaManagedAgentsAlwaysAskPolicy or BetaManagedAgentsAutoPolicy`

                      Permission policy for tool execution.

                      - `BetaManagedAgentsAlwaysAllowPolicy object`

                        Tool calls are automatically approved without user confirmation.

                      - `BetaManagedAgentsAlwaysAskPolicy object`

                        Tool calls require user confirmation before execution.

                      - `BetaManagedAgentsAutoPolicy object`

                        The server decides each tool call individually: it judges, from the tool, its input, and the session content so far, whether the call is safe to execute or high-risk, and evaluates it to allow when judged safe and to deny when judged high-risk. A call the server cannot reach a judgement on evaluates to ask, or for some causes to deny, for example when the organization is out of credits or has reached a spend limit.

                  - `BetaManagedAgentsReadToolConfig object`

                    Configuration for the read tool.

                    - `type: "read"`

                    - `enabled: boolean`

                    - `name: "read"`

                    - `permission_policy: BetaManagedAgentsAlwaysAllowPolicy or BetaManagedAgentsAlwaysAskPolicy or BetaManagedAgentsAutoPolicy`

                      Permission policy for tool execution.

                      - `BetaManagedAgentsAlwaysAllowPolicy object`

                        Tool calls are automatically approved without user confirmation.

                      - `BetaManagedAgentsAlwaysAskPolicy object`

                        Tool calls require user confirmation before execution.

                      - `BetaManagedAgentsAutoPolicy object`

                        The server decides each tool call individually: it judges, from the tool, its input, and the session content so far, whether the call is safe to execute or high-risk, and evaluates it to allow when judged safe and to deny when judged high-risk. A call the server cannot reach a judgement on evaluates to ask, or for some causes to deny, for example when the organization is out of credits or has reached a spend limit.

                  - `BetaManagedAgentsWriteToolConfig object`

                    Configuration for the write tool.

                    - `type: "write"`

                    - `enabled: boolean`

                    - `name: "write"`

                    - `permission_policy: BetaManagedAgentsAlwaysAllowPolicy or BetaManagedAgentsAlwaysAskPolicy or BetaManagedAgentsAutoPolicy`

                      Permission policy for tool execution.

                      - `BetaManagedAgentsAlwaysAllowPolicy object`

                        Tool calls are automatically approved without user confirmation.

                      - `BetaManagedAgentsAlwaysAskPolicy object`

                        Tool calls require user confirmation before execution.

                      - `BetaManagedAgentsAutoPolicy object`

                        The server decides each tool call individually: it judges, from the tool, its input, and the session content so far, whether the call is safe to execute or high-risk, and evaluates it to allow when judged safe and to deny when judged high-risk. A call the server cannot reach a judgement on evaluates to ask, or for some causes to deny, for example when the organization is out of credits or has reached a spend limit.

                  - `BetaManagedAgentsGlobToolConfig object`

                    Configuration for the glob tool.

                    - `type: "glob"`

                    - `enabled: boolean`

                    - `name: "glob"`

                    - `permission_policy: BetaManagedAgentsAlwaysAllowPolicy or BetaManagedAgentsAlwaysAskPolicy or BetaManagedAgentsAutoPolicy`

                      Permission policy for tool execution.

                      - `BetaManagedAgentsAlwaysAllowPolicy object`

                        Tool calls are automatically approved without user confirmation.

                      - `BetaManagedAgentsAlwaysAskPolicy object`

                        Tool calls require user confirmation before execution.

                      - `BetaManagedAgentsAutoPolicy object`

                        The server decides each tool call individually: it judges, from the tool, its input, and the session content so far, whether the call is safe to execute or high-risk, and evaluates it to allow when judged safe and to deny when judged high-risk. A call the server cannot reach a judgement on evaluates to ask, or for some causes to deny, for example when the organization is out of credits or has reached a spend limit.

                  - `BetaManagedAgentsGrepToolConfig object`

                    Configuration for the grep tool.

                    - `type: "grep"`

                    - `enabled: boolean`

                    - `name: "grep"`

                    - `permission_policy: BetaManagedAgentsAlwaysAllowPolicy or BetaManagedAgentsAlwaysAskPolicy or BetaManagedAgentsAutoPolicy`

                      Permission policy for tool execution.

                      - `BetaManagedAgentsAlwaysAllowPolicy object`

                        Tool calls are automatically approved without user confirmation.

                      - `BetaManagedAgentsAlwaysAskPolicy object`

                        Tool calls require user confirmation before execution.

                      - `BetaManagedAgentsAutoPolicy object`

                        The server decides each tool call individually: it judges, from the tool, its input, and the session content so far, whether the call is safe to execute or high-risk, and evaluates it to allow when judged safe and to deny when judged high-risk. A call the server cannot reach a judgement on evaluates to ask, or for some causes to deny, for example when the organization is out of credits or has reached a spend limit.

                  - `BetaManagedAgentsWebFetchToolConfig object`

                    Configuration for the web_fetch tool.

                    - `type: "web_fetch"`

                    - `enabled: boolean`

                    - `name: "web_fetch"`

                    - `permission_policy: BetaManagedAgentsAlwaysAllowPolicy or BetaManagedAgentsAlwaysAskPolicy or BetaManagedAgentsAutoPolicy`

                      Permission policy for tool execution.

                      - `BetaManagedAgentsAlwaysAllowPolicy object`

                        Tool calls are automatically approved without user confirmation.

                      - `BetaManagedAgentsAlwaysAskPolicy object`

                        Tool calls require user confirmation before execution.

                      - `BetaManagedAgentsAutoPolicy object`

                        The server decides each tool call individually: it judges, from the tool, its input, and the session content so far, whether the call is safe to execute or high-risk, and evaluates it to allow when judged safe and to deny when judged high-risk. A call the server cannot reach a judgement on evaluates to ask, or for some causes to deny, for example when the organization is out of credits or has reached a spend limit.

                    - `url_sources: BetaManagedAgentsWebFetchURLSources or null`

                      Which sources contribute URLs the tool may fetch, always in the object form. Null when not set, which allows every source.

                      - `client_tool_results: BetaManagedAgentsWebFetchURLSourceToolFilter or null`

                        Which custom tools' results contribute URLs that may be fetched. Null when not set, which allows every custom tool's results.

                        - `BetaManagedAgentsWebFetchURLSourceAll object`

                          Every URL from this source may be fetched. This is the default.

                          - `type: "all"`

                        - `BetaManagedAgentsWebFetchURLSourceNone object`

                          This source contributes no URLs that may be fetched.

                          - `type: "none"`

                        - `BetaManagedAgentsWebFetchURLSourceOnly object`

                          Only the named tools' results contribute URLs that may be fetched.

                          - `type: "only"`

                          - `tools: array of BetaManagedAgentsWebFetchURLSourceToolReference`

                            The tools whose results contribute. Between 1 and 128 entries, each with a different name. An empty list is rejected; use "none" to allow no tool's results.

                            - `type: "tool_reference"`

                              Must be "tool_reference".

                            - `name: string`

                              Name of the tool. Compared exactly, so upper and lower case letters are different.

                              minLength: 1, maxLength: 128

                        - `BetaManagedAgentsWebFetchURLSourceExcept object`

                          Every tool's results contribute URLs that may be fetched, except the named tools' results.

                          - `type: "except"`

                          - `tools: array of BetaManagedAgentsWebFetchURLSourceToolReference`

                            The tools whose results do not contribute. Between 1 and 128 entries, each with a different name. An empty list is rejected; use "all" to leave out no tool's results.

                            - `type: "tool_reference"`

                              Must be "tool_reference".

                            - `name: string`

                              Name of the tool. Compared exactly, so upper and lower case letters are different.

                              minLength: 1, maxLength: 128

                      - `server_tool_results: BetaManagedAgentsWebFetchURLSourceToolFilter or null`

                        Which of the web_search and web_fetch tools' results contribute URLs that may be fetched. Null when not set, which allows both.

                      - `user_input: BetaManagedAgentsWebFetchURLSourceUserInput or null`

                        Whether URLs in the text of user messages may be fetched. Null when not set, which allows them.

                        - `BetaManagedAgentsWebFetchURLSourceAll object`

                          Every URL from this source may be fetched. This is the default.

                        - `BetaManagedAgentsWebFetchURLSourceNone object`

                          This source contributes no URLs that may be fetched.

                    - `allowed_domains: optional array of string`

                    - `blocked_domains: optional array of string`

                    - `max_content_tokens: optional number or null`

                      format: int32

                  - `BetaManagedAgentsWebSearchToolConfig object`

                    Configuration for the web_search tool.

                    - `type: "web_search"`

                    - `enabled: boolean`

                    - `name: "web_search"`

                    - `permission_policy: BetaManagedAgentsAlwaysAllowPolicy or BetaManagedAgentsAlwaysAskPolicy or BetaManagedAgentsAutoPolicy`

                      Permission policy for tool execution.

                      - `BetaManagedAgentsAlwaysAllowPolicy object`

                        Tool calls are automatically approved without user confirmation.

                      - `BetaManagedAgentsAlwaysAskPolicy object`

                        Tool calls require user confirmation before execution.

                      - `BetaManagedAgentsAutoPolicy object`

                        The server decides each tool call individually: it judges, from the tool, its input, and the session content so far, whether the call is safe to execute or high-risk, and evaluates it to allow when judged safe and to deny when judged high-risk. A call the server cannot reach a judgement on evaluates to ask, or for some causes to deny, for example when the organization is out of credits or has reached a spend limit.

                    - `allowed_domains: optional array of string`

                    - `blocked_domains: optional array of string`

                    - `user_location: optional BetaManagedAgentsUserLocation or null`

                      Approximate user location for search result localization.

                      - `type: "approximate"`

                        Location precision. Only "approximate" is supported.

                      - `city: optional string or null`

                        City name.

                        minLength: 1, maxLength: 255

                      - `country: optional string or null`

                        Two-letter ISO 3166-1 country code, uppercase.

                        pattern: ^[A-Z]{2}$

                      - `region: optional string or null`

                        Region or state name.

                        minLength: 1, maxLength: 255

                      - `timezone: optional string or null`

                        IANA timezone identifier, e.g. "America/Los_Angeles".

                        minLength: 1, maxLength: 255

                - `default_config: BetaManagedAgentsAgentToolsetDefaultConfig`

                  Resolved default configuration for agent tools.

                  - `enabled: boolean`

                  - `permission_policy: BetaManagedAgentsAlwaysAllowPolicy or BetaManagedAgentsAlwaysAskPolicy or BetaManagedAgentsAutoPolicy`

                    Permission policy for tool execution.

                    - `BetaManagedAgentsAlwaysAllowPolicy object`

                      Tool calls are automatically approved without user confirmation.

                    - `BetaManagedAgentsAlwaysAskPolicy object`

                      Tool calls require user confirmation before execution.

                    - `BetaManagedAgentsAutoPolicy object`

                      The server decides each tool call individually: it judges, from the tool, its input, and the session content so far, whether the call is safe to execute or high-risk, and evaluates it to allow when judged safe and to deny when judged high-risk. A call the server cannot reach a judgement on evaluates to ask, or for some causes to deny, for example when the organization is out of credits or has reached a spend limit.

              - `BetaManagedAgentsMCPToolset object`

                - `type: "mcp_toolset"`

                - `configs: array of BetaManagedAgentsMCPToolConfig`

                  - `enabled: boolean`

                  - `name: string`

                  - `permission_policy: BetaManagedAgentsAlwaysAllowPolicy or BetaManagedAgentsAlwaysAskPolicy or BetaManagedAgentsAutoPolicy`

                    Permission policy for tool execution.

                    - `BetaManagedAgentsAlwaysAllowPolicy object`

                      Tool calls are automatically approved without user confirmation.

                    - `BetaManagedAgentsAlwaysAskPolicy object`

                      Tool calls require user confirmation before execution.

                    - `BetaManagedAgentsAutoPolicy object`

                      The server decides each tool call individually: it judges, from the tool, its input, and the session content so far, whether the call is safe to execute or high-risk, and evaluates it to allow when judged safe and to deny when judged high-risk. A call the server cannot reach a judgement on evaluates to ask, or for some causes to deny, for example when the organization is out of credits or has reached a spend limit.

                - `default_config: BetaManagedAgentsMCPToolsetDefaultConfig`

                  Resolved default configuration for all tools from an MCP server.

                  - `enabled: boolean`

                  - `permission_policy: BetaManagedAgentsAlwaysAllowPolicy or BetaManagedAgentsAlwaysAskPolicy or BetaManagedAgentsAutoPolicy`

                    Permission policy for tool execution.

                    - `BetaManagedAgentsAlwaysAllowPolicy object`

                      Tool calls are automatically approved without user confirmation.

                    - `BetaManagedAgentsAlwaysAskPolicy object`

                      Tool calls require user confirmation before execution.

                    - `BetaManagedAgentsAutoPolicy object`

                      The server decides each tool call individually: it judges, from the tool, its input, and the session content so far, whether the call is safe to execute or high-risk, and evaluates it to allow when judged safe and to deny when judged high-risk. A call the server cannot reach a judgement on evaluates to ask, or for some causes to deny, for example when the organization is out of credits or has reached a spend limit.

                - `mcp_server_name: string`

              - `BetaManagedAgentsCustomTool object`

                A custom tool as returned in API responses.

                - `type: "custom"`

                - `description: string`

                - `input_schema: BetaManagedAgentsCustomToolInputSchema`

                  JSON Schema for custom tool input parameters.

                  - `type: "object"`

                  - `properties: optional map[unknown] or null`

                  - `required: optional array of string or null`

                - `name: string`

                - `permission_policy: optional BetaManagedAgentsAlwaysAllowPolicy or BetaManagedAgentsAlwaysAskPolicy or BetaManagedAgentsAutoPolicy`

                  Permission policy for this tool. Can be absent when none was set, which means always_allow.

                  - `BetaManagedAgentsAlwaysAllowPolicy object`

                    Tool calls are automatically approved without user confirmation.

                  - `BetaManagedAgentsAlwaysAskPolicy object`

                    Tool calls require user confirmation before execution.

                  - `BetaManagedAgentsAutoPolicy object`

                    The server decides each tool call individually: it judges, from the tool, its input, and the session content so far, whether the call is safe to execute or high-risk, and evaluates it to allow when judged safe and to deny when judged high-risk. A call the server cannot reach a judgement on evaluates to ask, or for some causes to deny, for example when the organization is out of credits or has reached a spend limit.

            - `version: number`

              format: int32

          - `BetaManagedAgentsAdvisor object`

            Platform advisor roster entry: a model the session's primary thread may consult mid-turn.

            - `type: "advisor"`

            - `model: string`

              The advisor model id.

      - `BetaManagedAgentsSessionMultiagent20261001 object`

        Resolved multiagent configuration with three members, as copied to the `session` at creation.

        - `type: "multiagent_20261001"`

        - `advisor: BetaManagedAgentsMultiagentAdvisor`

          Whether the session's primary thread can consult an advisor model.

          - `BetaManagedAgentsMultiagentAdvisorEnabled object`

            The session's primary thread can consult `model` mid-turn.

            - `type: "enabled"`

            - `model: string`

              The advisor model id.

          - `BetaManagedAgentsMultiagentAdvisorDisabled object`

            The agent has no advisor.

            - `type: "disabled"`

        - `subagents: BetaManagedAgentsSessionMultiagentSubagents`

          Whether the agent can spawn session threads.

          - `BetaManagedAgentsSessionMultiagentSubagentsEnabled object`

            The agent can spawn session threads.

            - `type: "enabled"`

            - `inline_agents: BetaManagedAgentsMultiagentInlineAgents`

              Whether the agent can define inline agents, which are not saved, when it spawns session threads.

              - `BetaManagedAgentsMultiagentInlineAgentsEnabled object`

                The agent can define inline agents.

                - `type: "enabled"`

              - `BetaManagedAgentsMultiagentInlineAgentsDisabled object`

                The agent cannot define inline agents.

                - `type: "disabled"`

            - `predefined_agents: array of BetaManagedAgentsSessionThreadAgent`

              Full `agent` definitions of the predefined agents, which are saved agents that this agent can spawn as session threads.

              - `type: "agent"`

              - `id: string`

              - `description: string or null`

              - `execution_identity: BetaManagedAgentsExecutionIdentity`

                Execution principal snapshotted from the agent at session creation. Always present; `{"type": "service_account"}` when runs carry no customer-named principal.

              - `mcp_servers: array of BetaManagedAgentsMCPServerURLDefinition`

              - `model: BetaManagedAgentsModelConfig`

                Model identifier and configuration.

              - `name: string`

              - `skills: array of BetaManagedAgentsAnthropicSkill or BetaManagedAgentsCustomSkill`

              - `system: string or null`

              - `tools: array of BetaManagedAgentsAgentToolset20260401 or BetaManagedAgentsMCPToolset or BetaManagedAgentsCustomTool`

              - `version: number`

                format: int32

          - `BetaManagedAgentsMultiagentSubagentsDisabled object`

            The agent cannot spawn session threads.

            - `type: "disabled"`

        - `workflows: BetaManagedAgentsSessionMultiagentWorkflows`

          Whether the agent can start workflow runs.

          - `BetaManagedAgentsSessionMultiagentWorkflowsEnabled object`

            The agent can start workflow runs.

            - `type: "enabled"`

            - `inline_agents: BetaManagedAgentsMultiagentInlineAgents`

              Whether a run's plan can define inline agents, which are not saved.

            - `predefined_agents: array of BetaManagedAgentsSessionThreadAgent`

              Full `agent` definitions of the predefined agents, which are saved agents that a run's plan can use.

              - `type: "agent"`

              - `id: string`

              - `description: string or null`

              - `execution_identity: BetaManagedAgentsExecutionIdentity`

                Execution principal snapshotted from the agent at session creation. Always present; `{"type": "service_account"}` when runs carry no customer-named principal.

              - `mcp_servers: array of BetaManagedAgentsMCPServerURLDefinition`

              - `model: BetaManagedAgentsModelConfig`

                Model identifier and configuration.

              - `name: string`

              - `skills: array of BetaManagedAgentsAnthropicSkill or BetaManagedAgentsCustomSkill`

              - `system: string or null`

              - `tools: array of BetaManagedAgentsAgentToolset20260401 or BetaManagedAgentsMCPToolset or BetaManagedAgentsCustomTool`

              - `version: number`

                format: int32

          - `BetaManagedAgentsMultiagentWorkflowsDisabled object`

            The agent cannot start workflow runs.

            - `type: "disabled"`

    - `name: string`

    - `skills: array of BetaManagedAgentsAnthropicSkill or BetaManagedAgentsCustomSkill`

      - `BetaManagedAgentsAnthropicSkill object`

        A resolved Anthropic-managed skill.

      - `BetaManagedAgentsCustomSkill object`

        A resolved user-created custom skill.

    - `system: string or null`

    - `tools: array of BetaManagedAgentsAgentToolset20260401 or BetaManagedAgentsMCPToolset or BetaManagedAgentsCustomTool`

      - `BetaManagedAgentsAgentToolset20260401 object`

      - `BetaManagedAgentsMCPToolset object`

      - `BetaManagedAgentsCustomTool object`

        A custom tool as returned in API responses.

    - `version: number`

      format: int32

  - `archived_at: string or null`

    When the session was archived. Null if not archived.

    format: date-time

  - `async_tools: BetaManagedAgentsSessionAsyncTools`

    Whether the agent can keep working and respond to messages while its tool calls run.

    - `BetaManagedAgentsSessionAsyncToolsEnabled object`

      The agent can keep working while its tool calls run.

      - `type: "enabled"`

    - `BetaManagedAgentsSessionAsyncToolsDisabled object`

      The agent waits for the results of its tool calls before resuming work.

      - `type: "disabled"`

  - `budget: BetaManagedAgentsBudgetLimit or null`

    The session's enforced spend ceiling, or null when no budget is set.

    - `type: "limit"`

    - `max_list_cost: BetaMonetaryAmount`

      Maximum list cost the session may accrue. List price is used regardless of any negotiated discount, so the cap fires at or before the actual charge.

      - `amount: string`

        Amount in minor units of the currency, as an integer decimal string with no leading zeros: "2500" is $25.00 and "50" is fifty cents. A string rather than a number so no float rounding is ever applied.

        maxLength: 19, pattern: ^(0|[1-9]\d*)$

      - `currency: BetaCurrency`

        Uppercase ISO-4217 currency code. `USD` is the only currency currently supported; the accepted set is closed and grows only when a new currency is priced.

  - `created_at: string`

    A timestamp in RFC 3339 format

    format: date-time

  - `environment_id: string`

  - `metadata: map[string]`

  - `outcome_evaluations: array of BetaManagedAgentsOutcomeEvaluationResource`

    Per-outcome evaluation state. One entry per `define_outcome` event sent to the session.

    - `type: "outcome_evaluation"`

    - `completed_at: string or null`

      When the outcome reached a terminal result. Null while `pending`/`running`/`evaluating`.

      format: date-time

    - `description: string`

      What the agent should produce.

    - `explanation: string or null`

      Grader's verdict text from the most recent evaluation. For `satisfied`, explains why criteria are met; for `needs_revision` (intermediate), what's missing; for `failed`, why unrecoverable.

    - `iteration: number`

      0-indexed revision cycle the outcome is currently on.

      format: int32

    - `outcome_id: string`

      Server-generated outc_ ID for this outcome.

    - `result: string`

      Current evaluation state. `pending` before the agent begins work; `running` while producing or revising; `evaluating` while the grader scores; `satisfied`/`max_iterations_reached`/`failed`/`interrupted` are terminal.

  - `resources: array of BetaManagedAgentsSessionResource`

    - `BetaManagedAgentsGitHubRepositoryResource object`

      - `type: "github_repository"`

      - `id: string`

      - `created_at: string`

        A timestamp in RFC 3339 format

        format: date-time

      - `mount_path: string`

      - `updated_at: string`

        A timestamp in RFC 3339 format

        format: date-time

      - `url: string`

      - `checkout: optional BetaManagedAgentsBranchCheckout or BetaManagedAgentsCommitCheckout or null`

        - `BetaManagedAgentsBranchCheckout object`

          - `type: "branch"`

          - `name: string`

            Branch name to check out.

            minLength: 1, maxLength: 255

        - `BetaManagedAgentsCommitCheckout object`

          - `type: "commit"`

          - `sha: string`

            Full commit SHA to check out.

            minLength: 7, maxLength: 64, pattern: ^[0-9a-fA-F]+$

    - `BetaManagedAgentsFileResource object`

      - `type: "file"`

      - `id: string`

      - `created_at: string`

        A timestamp in RFC 3339 format

        format: date-time

      - `file_id: string`

      - `mount_path: string`

      - `updated_at: string`

        A timestamp in RFC 3339 format

        format: date-time

    - `BetaManagedAgentsMemoryStoreResource object`

      A memory store attached to an agent session.

      - `type: "memory_store"`

      - `memory_store_id: string`

        The memory store ID (memstore_...). Must belong to the caller's organization and workspace.

        pattern: ^memstore_[a-zA-Z0-9_]+$

      - `access: optional "read_write" or "read_only" or null`

        Access mode for the mounted store. Defaults to `read_write`. `read_only` mounts the store as a read-only filesystem.

        - `"read_write"`

        - `"read_only"`

      - `description: optional string`

        Description of the memory store, snapshotted at attach time. Rendered into the agent's system prompt. Empty string when the store has no description.

      - `instructions: optional string or null`

        Per-attachment guidance for the agent on how to use this store. Rendered into the memory section of the system prompt. Max 4096 chars.

        maxLength: 4096

      - `mount_path: optional string or null`

        Filesystem path where the store is mounted in the session container, e.g. /mnt/memory/user-preferences. Derived from the store's name. Output-only.

      - `name: optional string or null`

        Display name of the memory store, snapshotted at attach time. Later edits to the store's name do not propagate to this resource.

  - `stats: BetaManagedAgentsSessionStats`

    Timing statistics for the session.

    - `active_seconds: optional number`

      Cumulative time in seconds the session spent in `running` status. Excludes idle time.

      format: double

    - `duration_seconds: optional number`

      Elapsed time since session creation in seconds. For terminated sessions, frozen at the final update.

      format: double

  - `status: "rescheduling" or "running" or "idle" or "terminated"`

    - `"rescheduling"`

      Transient error occurred, retrying automatically.

    - `"running"`

      Agent is actively executing.

    - `"idle"`

      Agent is waiting for input, including user messages or tool confirmations. Sessions start in idle.

    - `"terminated"`

      Session has ended, either due to an error or completion.

  - `title: string or null`

  - `updated_at: string`

    A timestamp in RFC 3339 format

    format: date-time

  - `usage: BetaManagedAgentsSessionUsage`

    Cumulative token usage for the session.

    - `active_seconds: optional number`

      Cumulative time in seconds during which the session had at least one thread in running status. Overlapping activity from concurrent threads is counted once, unlike `stats.active_seconds`, which sums each thread's own active time. This is the duration the session's runtime cost is priced on.

      format: double

    - `cache_creation: optional BetaManagedAgentsCacheCreationUsage`

      Tokens used to create prompt cache entries, broken down by cache TTL.

      - `ephemeral_1h_input_tokens: optional number`

        Tokens used to create 1-hour ephemeral cache entries.

        format: int64

      - `ephemeral_5m_input_tokens: optional number`

        Tokens used to create 5-minute ephemeral cache entries.

        format: int64

    - `cache_read_input_tokens: optional number`

      Total tokens read from prompt cache.

      format: int64

    - `input_tokens: optional number`

      Total input tokens consumed across all turns.

      format: int64

    - `list_cost: optional BetaMonetaryAmount or null`

      Cumulative list cost of the session across all turns, priced at public list rates. Absent until cost tracking is available for the session.

    - `output_tokens: optional number`

      Total output tokens generated across all turns.

      format: int64

    - `server_tool_use: optional BetaManagedAgentsServerToolUsage or null`

      Cumulative server-executed tool usage across all turns. Absent until server-tool tracking is available for the session.

      - `web_fetch_requests: optional number`

        Number of server-executed web fetch requests.

        format: int32

      - `web_search_requests: optional number`

        Number of server-executed web search requests.

        format: int32

  - `vault_ids: array of string`

    Vault IDs attached to the session at creation. Empty when no vaults were supplied.

  - `deployment_id: optional string or null`

    Deployment ID when the session was created from a deployment reference. Null otherwise.

## Example

```bash
curl https://api.anthropic.com/v1/sessions/$SESSION_ID/archive \
    -X POST \
    -H 'Content-Length: 0' \
    -H 'anthropic-version: 2026-10-21' \
    -H 'anthropic-beta: managed-agents-2026-04-01' \
    -H "Authorization: Bearer $ANTHROPIC_API_KEY"
```

### Response (200)

```json
{
  "id": "sesn_011CZkZAtmR3yMPDzynEDxu7",
  "agent": {
    "id": "agent_011CZkYpogX7uDKUyvBTophP",
    "description": "A general-purpose starter agent.",
    "execution_identity": {
      "type": "service_account"
    },
    "mcp_servers": [
      {
        "name": "example-mcp",
        "type": "url",
        "url": "https://example-server.modelcontextprotocol.io/sse"
      }
    ],
    "model": {
      "id": "claude-opus-5-5",
      "effort": {
        "type": "low"
      },
      "inference_geo": "inference_geo",
      "speed": "standard"
    },
    "multiagent": null,
    "name": "My First Agent",
    "skills": [
      {
        "skill_id": "xlsx",
        "type": "anthropic",
        "version": "1"
      },
      {
        "skill_id": "skill_011CZkZFNu9hAbo3jZPRgTmx",
        "type": "custom",
        "version": "2"
      }
    ],
    "system": "You are a general-purpose agent that can research, write code, run commands, and use connected tools to complete the user's task end to end.",
    "tools": [
      {
        "configs": [],
        "default_config": {
          "enabled": true,
          "permission_policy": {
            "type": "always_ask"
          }
        },
        "type": "agent_toolset_20260401"
      }
    ],
    "type": "agent",
    "version": 1
  },
  "archived_at": null,
  "async_tools": {
    "type": "disabled"
  },
  "budget": null,
  "created_at": "2026-03-15T10:00:00Z",
  "environment_id": "env_011CZkZ9X2dpNyB7HsEFoRfW",
  "metadata": {},
  "outcome_evaluations": [
    {
      "completed_at": "2026-03-15T10:02:31Z",
      "description": "Produce a 2-page summary as summary.md",
      "explanation": "All five sections present with inline citations.",
      "iteration": 0,
      "outcome_id": "outc_011CZkZRSw2kEfs6ncTVmjxP",
      "result": "satisfied",
      "type": "outcome_evaluation"
    }
  ],
  "resources": [
    {
      "id": "sesrsc_011CZkZBJq5dWxk9fVLNcPht",
      "created_at": "2026-03-15T10:00:00Z",
      "file_id": "file_011CNha8iCJcU1wXNR6q4V8w",
      "mount_path": "/uploads/receipt.pdf",
      "type": "file",
      "updated_at": "2026-03-15T10:00:00Z"
    },
    {
      "id": "sesrsc_011CZkZCKr6eXym1gWMPdQiu",
      "created_at": "2026-03-15T10:00:00Z",
      "mount_path": "/workspace/example-repo",
      "type": "github_repository",
      "updated_at": "2026-03-15T10:00:00Z",
      "url": "https://github.com/example-org/example-repo",
      "checkout": {
        "name": "main",
        "type": "branch"
      }
    }
  ],
  "stats": {
    "active_seconds": 0,
    "duration_seconds": 0
  },
  "status": "idle",
  "title": "Order #1234 inquiry",
  "type": "session",
  "updated_at": "2026-03-15T10:00:00Z",
  "usage": {
    "active_seconds": 0,
    "cache_creation": {
      "ephemeral_1h_input_tokens": 0,
      "ephemeral_5m_input_tokens": 0
    },
    "cache_read_input_tokens": 0,
    "input_tokens": 0,
    "list_cost": {
      "amount": "2500",
      "currency": "USD"
    },
    "output_tokens": 0,
    "server_tool_use": {
      "web_fetch_requests": 0,
      "web_search_requests": 3
    }
  },
  "vault_ids": [
    "vlt_011CZkZDLs7fYzm1hXNPeRjv"
  ],
  "deployment_id": "deployment_id"
}
```

## Example (Claude Platform on AWS)

```bash
curl https://aws-external-anthropic.$AWS_REGION.api.aws/v1/sessions/$SESSION_ID/archive \
    -X POST \
    -H 'anthropic-version: 2026-10-21' \
    -H 'anthropic-beta: managed-agents-2026-04-01' \
    --aws-sigv4 "aws:amz:$AWS_REGION:aws-external-anthropic" \
    --user "$AWS_ACCESS_KEY_ID:$AWS_SECRET_ACCESS_KEY" \
    -H "x-amz-security-token: $AWS_SESSION_TOKEN" \
    -H "anthropic-workspace-id: $ANTHROPIC_AWS_WORKSPACE_ID"
```

## Example (Google Cloud, Anthropic managed)

```bash
curl https://claude.googleapis.com/v1/projects/$ANTHROPIC_GOOGLE_CLOUD_PROJECT/locations/global/workspaces/$ANTHROPIC_GOOGLE_CLOUD_WORKSPACE_ID/invoke/v1/sessions/$SESSION_ID/archive \
    -X POST \
    -H 'Content-Length: 0' \
    -H 'anthropic-version: 2026-10-21' \
    -H 'anthropic-beta: managed-agents-2026-04-01' \
    -H "Authorization: Bearer $(gcloud auth application-default print-access-token)"
```