---
title: Archive Session Thread (Amazon Bedrock)
url: https://platform.claude.com/docs/en/api/beta/bedrock/sessions/threads/archive
---

# Archive Session Thread (Amazon Bedrock)

**POST** `/anthropic/v1/sessions/{session_id}/threads/{thread_id}/archive`

Archive Session Thread

## Path parameters

- `session_id: string`

  Unique identifier of the session the thread belongs to.

- `thread_id: string`

  Unique identifier of the thread to archive.

## Headers

- `"anthropic-version": optional string`

  The version of the Claude API you want to use.

  Read more about versioning and our version history [here](https://platform.claude.com/docs/en/api/versioning?sdk=http).

- `"anthropic-beta": optional array of AnthropicBeta`

  This endpoint is in beta: requests must send `managed-agents-2026-04-01` in this header.

  - `string`

  - `"computer-use-2024-10-22"`

  - `"computer-use-2025-01-24"`

  - `"output-128k-2025-02-19"`

  - `"mcp-client-2025-04-04"`

  - `"mcp-client-2025-11-20"`

  - `"dev-full-thinking-2025-05-14"`

  - `"interleaved-thinking-2025-05-14"`

  - `"code-execution-2025-05-22"`

  - `"context-1m-2025-08-07"`

  - `"context-management-2025-06-27"`

  - `"model-context-window-exceeded-2025-08-26"`

  - `"fast-mode-2026-02-01"`

  - `"output-300k-2026-03-24"`

  - `"user-profiles-2026-03-24"`

  - `"user-profiles-2026-08-18"`

  - `"user-profiles-2026-09-04"`

  - `"advisor-tool-2026-03-01"`

  - `"managed-agents-2026-04-01"`

  - `"dreaming-2026-04-21"`

  - `"thinking-token-count-2026-05-13"`

  - `"server-side-fallback-2026-06-01"`

  - `"server-side-fallback-2026-07-01"`

  - `"fallback-credit-2026-06-01"`

  - `"fallback-credit-2026-07-01"`

  - `"agent-memory-2026-07-22"`

  - `"mid-conversation-tool-changes-2026-07-01"`

  - `"compact-2026-01-12"`

  - `"computer-use-2025-11-24"`

  - `"mcp-tunnels-2026-06-22"`

  - `"structured-outputs-2025-11-13"`

  - `"task-budgets-2026-03-13"`

  - `"thinking-display-updates-2026-08-18"`

  - `"mid-conversation-output-config-2026-07-01"`

  - `"thinking-binding-controls-2026-08-01"`

  - `"mid-conversation-system-clear-at-2026-08-21"`

  - `"compact-2026-09-04"`

  - `"inline-tools-2026-09-15"`

  - `"mcp-client-2026-09-15"`

  - `"ce-plugins-2026-09-01"`

  - `"spend-limit-reads-2026-09-26"`

  - `"telemetry-destinations-2026-08-11"`

  - `"webhooks-2026-10-07"`

  - `"admin-user-sign-out-2026-10-08"`

  - `"message-threads-2026-08-12"`

  - `"analytics-usage-cost-2026-08-24"`

  - `"experimental-claude-tag-2026-10-21"`

  - `"admin-ip-allowlist-2026-10-22"`

  - `"ce-claude-code-managed-settings-2026-10-06"`

  - `"ce-connectors-2026-09-16"`

  - `"ce-project-tags-2026-10-09"`

  - `"efs-2026-10-01"`

  - `"google-managed-data-controls-2026-09-01"`

  - `"mcp-client-2026-11-21"`

  - `"platform-efs-attestation-2026-11-05"`

  - `"resumption-2026-10-08"`

  - `"thinking-display-titles-2026-12-01"`

  - `"user-profiles-billing-2026-10-01"`

## Returns

- `BetaManagedAgentsBedrockSessionThread object`

  An execution thread within a `session` on Amazon Bedrock. Each session has one primary thread plus zero or more child threads.

  - `type: "session_thread"`

  - `id: string`

    Unique identifier for this thread.

    pattern: ^sthr_(local_)?01[1-9A-HJ-NP-Za-km-z]{22}$

  - `agent: BetaManagedAgentsBedrockSessionThreadAgentEntry`

    Resolved agent definition for this thread. Snapshot of the agent at thread creation time.

    - `BetaManagedAgentsBedrockSessionThreadAgent object`

      Resolved `agent` definition for a single `session_thread` on Amazon Bedrock. Snapshot of the agent at thread creation time. The multiagent roster is not repeated here; read it from the session's `agent`.

      - `type: "agent"`

      - `id: string`

        Unique identifier of the agent.

      - `description: string or null`

        Description of what the agent does. Null if unset.

      - `mcp_servers: array of BetaManagedAgentsGatewayMCPServer`

        MCP servers the agent connects to.

        - `BetaManagedAgentsAWSAgentCoreGatewayMCPServer object`

          MCP server connection through an Amazon Bedrock AgentCore gateway as returned in API responses.

          - `type: "aws_agentcore_gateway"`

          - `gateway_arn: string`

            ARN of the gateway.

          - `name: string`

            Unique name of this server, referenced by mcp_toolset configurations.

      - `model: BetaManagedAgentsModelConfig`

        Model the agent uses.

        - `id: BetaManagedAgentsModel`

          The model that will power your agent.

          See [models](https://docs.anthropic.com/en/docs/models-overview) for additional details and options.

          - `"claude-opus-5-6"`

            Powerful intelligence for coding, knowledge work, and long-running agents

          - `"claude-sonnet-5-6"`

            Efficient model for coding and agents

          - `"claude-fable-5-2"`

            Built for the most ambitious work in coding, enterprise workflows, and the sciences

          - `"claude-haiku-5-5"`

            Fastest model for high-volume, real-time tasks

          - `"claude-sonnet-5-5"`

            Efficient model for coding and agents

          - `"claude-opus-5-5"`

            Powerful intelligence for coding, knowledge work, and long-running agents

          - `"claude-fable-5-1"`

            Frontier intelligence for ambitious tasks across coding, scientific discovery, and enterprise workflows

          - `"claude-sonnet-5"`

            Efficient model for coding and agents

          - `"claude-fable-5"`

            Next generation of intelligence for the hardest knowledge work and coding problems

          - `"claude-opus-5"`

            Powerful intelligence for long-running agents and coding

          - `"claude-opus-4-8"`

            Powerful intelligence for long-running agents and coding

          - `"claude-opus-4-7"`

            Powerful intelligence for long-running agents and coding

          - `"claude-opus-4-6"`

            Powerful intelligence for long-running agents and coding

          - `"claude-sonnet-4-6"`

            Best combination of speed and intelligence

          - `"claude-haiku-4-5"`

          - `"claude-haiku-4-5-20251001"`

          - `"claude-opus-4-5"`

            **Deprecated**: Will reach end-of-life on January 22, 2027. Please migrate to claude-opus-5-5. Visit https://docs.anthropic.com/en/docs/resources/model-deprecations for more information.

            Powerful intelligence for long-running agents and coding

          - `"claude-opus-4-5-20251101"`

            **Deprecated**: Will reach end-of-life on January 22, 2027. Please migrate to claude-opus-5-5. Visit https://docs.anthropic.com/en/docs/resources/model-deprecations for more information.

            Powerful intelligence for long-running agents and coding

          - `string`

        - `effort: optional BetaManagedAgentsEffortLow or BetaManagedAgentsEffortMedium or BetaManagedAgentsEffortHigh or 2 more`

          How hard Claude works on each inference call. One of `low`, `medium`, `high`, `xhigh`, `max`. Always present; resolved to the per-model default at save time when not supplied.

          - `BetaManagedAgentsEffortLow object`

            Low effort. Favors latency over reasoning depth.

            - `type: "low"`

          - `BetaManagedAgentsEffortMedium object`

            Medium effort. Balances latency and reasoning depth.

            - `type: "medium"`

          - `BetaManagedAgentsEffortHigh object`

            High effort. Favors reasoning depth.

            - `type: "high"`

          - `BetaManagedAgentsEffortXHigh object`

            Extra-high effort. Not all models accept this level.

            - `type: "xhigh"`

          - `BetaManagedAgentsEffortMax object`

            Maximum effort. Favors reasoning depth over latency.

            - `type: "max"`

        - `inference_geo: optional string`

          Geographic region for model inference. When unset, requests fall through to the workspace's default_inference_geo.

        - `speed: optional "standard" or "fast"`

          Inference speed mode. `fast` provides significantly faster output token generation at premium pricing. Defaults to `standard`. Not all models support `fast`; invalid combinations are rejected at create time.

          - `"standard"`

          - `"fast"`

      - `name: string`

        Human-readable name of the agent.

      - `skills: array of BetaManagedAgentsSandboxSkill`

        Folders of skills available to the agent, with `{session_id}` filled in.

        - `BetaManagedAgentsSandboxPathSkill object`

          A folder in the session's sandbox that contains skills, as returned in API responses.

          - `type: "sandbox_path"`

          - `path: string`

            Absolute path of the folder.

        - `BetaManagedAgentsS3MountSkill object`

          An S3 folder that contains skills, as returned in API responses.

          - `type: "s3_mount"`

          - `mount_path: string`

            Where the folder is mounted in the sandbox.

          - `region: string`

            AWS Region of the bucket.

          - `s3_uri: string`

            The S3 folder, with exactly one trailing `/`. `{session_id}` is returned as written.

      - `system: string or null`

        System prompt. Null if unset.

      - `tools: array of BetaManagedAgentsBedrockAgentTool`

        Tool configurations available to the agent.

        - `BetaManagedAgentsAgentToolset20260401 object`

          - `type: "agent_toolset_20260401"`

          - `configs: array of BetaManagedAgentsAgentToolConfig`

            - `BetaManagedAgentsBashToolConfig object`

              Configuration for the bash tool.

              - `type: "bash"`

              - `enabled: boolean`

              - `name: "bash"`

              - `permission_policy: BetaManagedAgentsAlwaysAllowPolicy or BetaManagedAgentsAlwaysAskPolicy or BetaManagedAgentsAutoPolicy`

                Permission policy for tool execution.

                - `BetaManagedAgentsAlwaysAllowPolicy object`

                  Tool calls are automatically approved without user confirmation.

                  - `type: "always_allow"`

                - `BetaManagedAgentsAlwaysAskPolicy object`

                  Tool calls require user confirmation before execution.

                  - `type: "always_ask"`

                - `BetaManagedAgentsAutoPolicy object`

                  The server decides each tool call individually: it judges, from the tool, its input, and the session content so far, whether the call is safe to execute or high-risk, and evaluates it to allow when judged safe and to deny when judged high-risk. A call the server cannot reach a judgement on evaluates to ask, or for some causes to deny, for example when the organization is out of credits or has reached a spend limit.

                  - `type: "auto"`

            - `BetaManagedAgentsEditToolConfig object`

              Configuration for the edit tool.

              - `type: "edit"`

              - `enabled: boolean`

              - `name: "edit"`

              - `permission_policy: BetaManagedAgentsAlwaysAllowPolicy or BetaManagedAgentsAlwaysAskPolicy or BetaManagedAgentsAutoPolicy`

                Permission policy for tool execution.

                - `BetaManagedAgentsAlwaysAllowPolicy object`

                  Tool calls are automatically approved without user confirmation.

                - `BetaManagedAgentsAlwaysAskPolicy object`

                  Tool calls require user confirmation before execution.

                - `BetaManagedAgentsAutoPolicy object`

                  The server decides each tool call individually: it judges, from the tool, its input, and the session content so far, whether the call is safe to execute or high-risk, and evaluates it to allow when judged safe and to deny when judged high-risk. A call the server cannot reach a judgement on evaluates to ask, or for some causes to deny, for example when the organization is out of credits or has reached a spend limit.

            - `BetaManagedAgentsReadToolConfig object`

              Configuration for the read tool.

              - `type: "read"`

              - `enabled: boolean`

              - `name: "read"`

              - `permission_policy: BetaManagedAgentsAlwaysAllowPolicy or BetaManagedAgentsAlwaysAskPolicy or BetaManagedAgentsAutoPolicy`

                Permission policy for tool execution.

                - `BetaManagedAgentsAlwaysAllowPolicy object`

                  Tool calls are automatically approved without user confirmation.

                - `BetaManagedAgentsAlwaysAskPolicy object`

                  Tool calls require user confirmation before execution.

                - `BetaManagedAgentsAutoPolicy object`

                  The server decides each tool call individually: it judges, from the tool, its input, and the session content so far, whether the call is safe to execute or high-risk, and evaluates it to allow when judged safe and to deny when judged high-risk. A call the server cannot reach a judgement on evaluates to ask, or for some causes to deny, for example when the organization is out of credits or has reached a spend limit.

            - `BetaManagedAgentsWriteToolConfig object`

              Configuration for the write tool.

              - `type: "write"`

              - `enabled: boolean`

              - `name: "write"`

              - `permission_policy: BetaManagedAgentsAlwaysAllowPolicy or BetaManagedAgentsAlwaysAskPolicy or BetaManagedAgentsAutoPolicy`

                Permission policy for tool execution.

                - `BetaManagedAgentsAlwaysAllowPolicy object`

                  Tool calls are automatically approved without user confirmation.

                - `BetaManagedAgentsAlwaysAskPolicy object`

                  Tool calls require user confirmation before execution.

                - `BetaManagedAgentsAutoPolicy object`

                  The server decides each tool call individually: it judges, from the tool, its input, and the session content so far, whether the call is safe to execute or high-risk, and evaluates it to allow when judged safe and to deny when judged high-risk. A call the server cannot reach a judgement on evaluates to ask, or for some causes to deny, for example when the organization is out of credits or has reached a spend limit.

            - `BetaManagedAgentsGlobToolConfig object`

              Configuration for the glob tool.

              - `type: "glob"`

              - `enabled: boolean`

              - `name: "glob"`

              - `permission_policy: BetaManagedAgentsAlwaysAllowPolicy or BetaManagedAgentsAlwaysAskPolicy or BetaManagedAgentsAutoPolicy`

                Permission policy for tool execution.

                - `BetaManagedAgentsAlwaysAllowPolicy object`

                  Tool calls are automatically approved without user confirmation.

                - `BetaManagedAgentsAlwaysAskPolicy object`

                  Tool calls require user confirmation before execution.

                - `BetaManagedAgentsAutoPolicy object`

                  The server decides each tool call individually: it judges, from the tool, its input, and the session content so far, whether the call is safe to execute or high-risk, and evaluates it to allow when judged safe and to deny when judged high-risk. A call the server cannot reach a judgement on evaluates to ask, or for some causes to deny, for example when the organization is out of credits or has reached a spend limit.

            - `BetaManagedAgentsGrepToolConfig object`

              Configuration for the grep tool.

              - `type: "grep"`

              - `enabled: boolean`

              - `name: "grep"`

              - `permission_policy: BetaManagedAgentsAlwaysAllowPolicy or BetaManagedAgentsAlwaysAskPolicy or BetaManagedAgentsAutoPolicy`

                Permission policy for tool execution.

                - `BetaManagedAgentsAlwaysAllowPolicy object`

                  Tool calls are automatically approved without user confirmation.

                - `BetaManagedAgentsAlwaysAskPolicy object`

                  Tool calls require user confirmation before execution.

                - `BetaManagedAgentsAutoPolicy object`

                  The server decides each tool call individually: it judges, from the tool, its input, and the session content so far, whether the call is safe to execute or high-risk, and evaluates it to allow when judged safe and to deny when judged high-risk. A call the server cannot reach a judgement on evaluates to ask, or for some causes to deny, for example when the organization is out of credits or has reached a spend limit.

            - `BetaManagedAgentsWebFetchToolConfig object`

              Configuration for the web_fetch tool.

              - `type: "web_fetch"`

              - `enabled: boolean`

              - `name: "web_fetch"`

              - `permission_policy: BetaManagedAgentsAlwaysAllowPolicy or BetaManagedAgentsAlwaysAskPolicy or BetaManagedAgentsAutoPolicy`

                Permission policy for tool execution.

                - `BetaManagedAgentsAlwaysAllowPolicy object`

                  Tool calls are automatically approved without user confirmation.

                - `BetaManagedAgentsAlwaysAskPolicy object`

                  Tool calls require user confirmation before execution.

                - `BetaManagedAgentsAutoPolicy object`

                  The server decides each tool call individually: it judges, from the tool, its input, and the session content so far, whether the call is safe to execute or high-risk, and evaluates it to allow when judged safe and to deny when judged high-risk. A call the server cannot reach a judgement on evaluates to ask, or for some causes to deny, for example when the organization is out of credits or has reached a spend limit.

              - `url_sources: BetaManagedAgentsWebFetchURLSources or null`

                Which sources contribute URLs the tool may fetch, always in the object form. Null when not set, which allows every source.

                - `client_tool_results: BetaManagedAgentsWebFetchURLSourceToolFilter or null`

                  Which custom tools' results contribute URLs that may be fetched. Null when not set, which allows every custom tool's results.

                  - `BetaManagedAgentsWebFetchURLSourceAll object`

                    Every URL from this source may be fetched. This is the default.

                    - `type: "all"`

                  - `BetaManagedAgentsWebFetchURLSourceNone object`

                    This source contributes no URLs that may be fetched.

                    - `type: "none"`

                  - `BetaManagedAgentsWebFetchURLSourceOnly object`

                    Only the named tools' results contribute URLs that may be fetched.

                    - `type: "only"`

                    - `tools: array of BetaManagedAgentsWebFetchURLSourceToolReference`

                      The tools whose results contribute. Between 1 and 128 entries, each with a different name. An empty list is rejected; use "none" to allow no tool's results.

                      - `type: "tool_reference"`

                        Must be "tool_reference".

                      - `name: string`

                        Name of the tool. Compared exactly, so upper and lower case letters are different.

                        minLength: 1, maxLength: 128

                  - `BetaManagedAgentsWebFetchURLSourceExcept object`

                    Every tool's results contribute URLs that may be fetched, except the named tools' results.

                    - `type: "except"`

                    - `tools: array of BetaManagedAgentsWebFetchURLSourceToolReference`

                      The tools whose results do not contribute. Between 1 and 128 entries, each with a different name. An empty list is rejected; use "all" to leave out no tool's results.

                      - `type: "tool_reference"`

                        Must be "tool_reference".

                      - `name: string`

                        Name of the tool. Compared exactly, so upper and lower case letters are different.

                        minLength: 1, maxLength: 128

                - `server_tool_results: BetaManagedAgentsWebFetchURLSourceToolFilter or null`

                  Which of the web_search and web_fetch tools' results contribute URLs that may be fetched. Null when not set, which allows both.

                - `user_input: BetaManagedAgentsWebFetchURLSourceUserInput or null`

                  Whether URLs in the text of user messages may be fetched. Null when not set, which allows them.

                  - `BetaManagedAgentsWebFetchURLSourceAll object`

                    Every URL from this source may be fetched. This is the default.

                  - `BetaManagedAgentsWebFetchURLSourceNone object`

                    This source contributes no URLs that may be fetched.

              - `allowed_domains: optional array of string`

              - `blocked_domains: optional array of string`

              - `max_content_tokens: optional number or null`

                format: int32

            - `BetaManagedAgentsWebSearchToolConfig object`

              Configuration for the web_search tool.

              - `type: "web_search"`

              - `enabled: boolean`

              - `name: "web_search"`

              - `permission_policy: BetaManagedAgentsAlwaysAllowPolicy or BetaManagedAgentsAlwaysAskPolicy or BetaManagedAgentsAutoPolicy`

                Permission policy for tool execution.

                - `BetaManagedAgentsAlwaysAllowPolicy object`

                  Tool calls are automatically approved without user confirmation.

                - `BetaManagedAgentsAlwaysAskPolicy object`

                  Tool calls require user confirmation before execution.

                - `BetaManagedAgentsAutoPolicy object`

                  The server decides each tool call individually: it judges, from the tool, its input, and the session content so far, whether the call is safe to execute or high-risk, and evaluates it to allow when judged safe and to deny when judged high-risk. A call the server cannot reach a judgement on evaluates to ask, or for some causes to deny, for example when the organization is out of credits or has reached a spend limit.

              - `allowed_domains: optional array of string`

              - `blocked_domains: optional array of string`

              - `user_location: optional BetaManagedAgentsUserLocation or null`

                Approximate user location for search result localization.

                - `type: "approximate"`

                  Location precision. Only "approximate" is supported.

                - `city: optional string or null`

                  City name.

                  minLength: 1, maxLength: 255

                - `country: optional string or null`

                  Two-letter ISO 3166-1 country code, uppercase.

                  pattern: ^[A-Z]{2}$

                - `region: optional string or null`

                  Region or state name.

                  minLength: 1, maxLength: 255

                - `timezone: optional string or null`

                  IANA timezone identifier, e.g. "America/Los_Angeles".

                  minLength: 1, maxLength: 255

          - `default_config: BetaManagedAgentsAgentToolsetDefaultConfig`

            Resolved default configuration for agent tools.

            - `enabled: boolean`

            - `permission_policy: BetaManagedAgentsAlwaysAllowPolicy or BetaManagedAgentsAlwaysAskPolicy or BetaManagedAgentsAutoPolicy`

              Permission policy for tool execution.

              - `BetaManagedAgentsAlwaysAllowPolicy object`

                Tool calls are automatically approved without user confirmation.

              - `BetaManagedAgentsAlwaysAskPolicy object`

                Tool calls require user confirmation before execution.

              - `BetaManagedAgentsAutoPolicy object`

                The server decides each tool call individually: it judges, from the tool, its input, and the session content so far, whether the call is safe to execute or high-risk, and evaluates it to allow when judged safe and to deny when judged high-risk. A call the server cannot reach a judgement on evaluates to ask, or for some causes to deny, for example when the organization is out of credits or has reached a spend limit.

        - `BetaManagedAgentsMCPToolset object`

          - `type: "mcp_toolset"`

          - `configs: array of BetaManagedAgentsMCPToolConfig`

            - `enabled: boolean`

            - `name: string`

            - `permission_policy: BetaManagedAgentsAlwaysAllowPolicy or BetaManagedAgentsAlwaysAskPolicy or BetaManagedAgentsAutoPolicy`

              Permission policy for tool execution.

              - `BetaManagedAgentsAlwaysAllowPolicy object`

                Tool calls are automatically approved without user confirmation.

              - `BetaManagedAgentsAlwaysAskPolicy object`

                Tool calls require user confirmation before execution.

              - `BetaManagedAgentsAutoPolicy object`

                The server decides each tool call individually: it judges, from the tool, its input, and the session content so far, whether the call is safe to execute or high-risk, and evaluates it to allow when judged safe and to deny when judged high-risk. A call the server cannot reach a judgement on evaluates to ask, or for some causes to deny, for example when the organization is out of credits or has reached a spend limit.

          - `default_config: BetaManagedAgentsMCPToolsetDefaultConfig`

            Resolved default configuration for all tools from an MCP server.

            - `enabled: boolean`

            - `permission_policy: BetaManagedAgentsAlwaysAllowPolicy or BetaManagedAgentsAlwaysAskPolicy or BetaManagedAgentsAutoPolicy`

              Permission policy for tool execution.

              - `BetaManagedAgentsAlwaysAllowPolicy object`

                Tool calls are automatically approved without user confirmation.

              - `BetaManagedAgentsAlwaysAskPolicy object`

                Tool calls require user confirmation before execution.

              - `BetaManagedAgentsAutoPolicy object`

                The server decides each tool call individually: it judges, from the tool, its input, and the session content so far, whether the call is safe to execute or high-risk, and evaluates it to allow when judged safe and to deny when judged high-risk. A call the server cannot reach a judgement on evaluates to ask, or for some causes to deny, for example when the organization is out of credits or has reached a spend limit.

          - `mcp_server_name: string`

        - `BetaManagedAgentsCustomTool object`

          A custom tool as returned in API responses.

          - `type: "custom"`

          - `description: string`

          - `input_schema: BetaManagedAgentsCustomToolInputSchema`

            JSON Schema for custom tool input parameters.

            - `type: "object"`

            - `properties: optional map[unknown] or null`

            - `required: optional array of string or null`

          - `name: string`

          - `permission_policy: optional BetaManagedAgentsAlwaysAllowPolicy or BetaManagedAgentsAlwaysAskPolicy or BetaManagedAgentsAutoPolicy`

            Permission policy for this tool. Can be absent when none was set, which means always_allow.

            - `BetaManagedAgentsAlwaysAllowPolicy object`

              Tool calls are automatically approved without user confirmation.

            - `BetaManagedAgentsAlwaysAskPolicy object`

              Tool calls require user confirmation before execution.

            - `BetaManagedAgentsAutoPolicy object`

              The server decides each tool call individually: it judges, from the tool, its input, and the session content so far, whether the call is safe to execute or high-risk, and evaluates it to allow when judged safe and to deny when judged high-risk. A call the server cannot reach a judgement on evaluates to ask, or for some causes to deny, for example when the organization is out of credits or has reached a spend limit.

        - `BetaManagedAgentsMemoryToolset20261030 object`

          The memory toolset of an agent, with every default filled in.

          - `type: "memory_toolset_20261030"`

          - `configs: array of BetaManagedAgentsMemoryToolConfig`

            The entries the request sent, in its order. Empty if it sent none.

            - `type: BetaManagedAgentsMemoryToolName`

              The same value as `name`.

              - `"memory_list"`

              - `"memory_read"`

              - `"memory_search"`

              - `"memory_write"`

              - `"memory_str_replace"`

              - `"memory_append"`

              - `"memory_delete"`

            - `enabled: boolean`

            - `name: BetaManagedAgentsMemoryToolName`

              Memory tool identifier. `memory_list`, `memory_read` and `memory_search` read. `memory_write`, `memory_str_replace`, `memory_append` and `memory_delete` write.

            - `permission_policy: BetaManagedAgentsAlwaysAllowPolicy or BetaManagedAgentsAlwaysAskPolicy or BetaManagedAgentsAutoPolicy`

              Permission policy for tool execution.

              - `BetaManagedAgentsAlwaysAllowPolicy object`

                Tool calls are automatically approved without user confirmation.

              - `BetaManagedAgentsAlwaysAskPolicy object`

                Tool calls require user confirmation before execution.

              - `BetaManagedAgentsAutoPolicy object`

                The server decides each tool call individually: it judges, from the tool, its input, and the session content so far, whether the call is safe to execute or high-risk, and evaluates it to allow when judged safe and to deny when judged high-risk. A call the server cannot reach a judgement on evaluates to ask, or for some causes to deny, for example when the organization is out of credits or has reached a spend limit.

          - `default_config: BetaManagedAgentsAgentToolsetDefaultConfig`

            Resolved default configuration for agent tools.

      - `version: number`

        Version of the agent the snapshot was taken from.

        format: int32

  - `archived_at: string or null`

    When the thread was archived. Null if not archived.

    format: date-time

  - `created_at: string`

    When the thread was created.

    format: date-time

  - `parent_thread_id: string or null`

    Parent thread that spawned this thread. Null for the primary thread.

    pattern: ^sthr_(local_)?01[1-9A-HJ-NP-Za-km-z]{22}$

  - `session_id: string`

    The session this thread belongs to.

  - `stats: BetaManagedAgentsSessionThreadStats or null`

    Timing statistics for this thread. Null until the thread first runs.

    - `active_seconds: optional number`

      Cumulative time in seconds the thread spent actively running. Excludes idle time.

      format: double

    - `duration_seconds: optional number`

      Elapsed time since thread creation in seconds. For archived threads, frozen at the final update.

      format: double

    - `startup_seconds: optional number`

      Time in seconds for the thread to begin running. Zero for child threads, which start immediately.

      format: double

  - `status: BetaManagedAgentsSessionThreadStatus`

    Current execution status of the thread.

    - `"running"`

    - `"idle"`

    - `"rescheduling"`

    - `"terminated"`

  - `updated_at: string`

    When the thread was last updated.

    format: date-time

  - `usage: BetaManagedAgentsSessionThreadUsage or null`

    Cumulative token usage for this thread. Null until the thread first runs.

    - `active_seconds: optional number`

      Cumulative time in seconds this thread spent in running status. Equal to `stats.active_seconds`; surfaced here so a thread's usage carries every quantity its cost is priced on.

      format: double

    - `cache_creation: optional BetaManagedAgentsCacheCreationUsage`

      Tokens used to create prompt cache entries, broken down by cache TTL.

      - `ephemeral_1h_input_tokens: optional number`

        Tokens used to create 1-hour ephemeral cache entries.

        format: int64

      - `ephemeral_5m_input_tokens: optional number`

        Tokens used to create 5-minute ephemeral cache entries.

        format: int64

    - `cache_read_input_tokens: optional number`

      Total tokens read from prompt cache.

      format: int64

    - `input_tokens: optional number`

      Total input tokens consumed across all turns.

      format: int64

    - `list_cost: optional BetaMonetaryAmount or null`

      Cumulative list cost of this thread across all turns, priced at public list rates. Absent until cost tracking is available for the thread. Each figure is rounded to the nearest cent independently and the session's aggregate `usage.list_cost` additionally includes session runtime, so per-thread costs do not sum exactly to the session figure; the session figure is authoritative and is what a budget is enforced against.

      - `amount: string`

        Amount in minor units of the currency, as an integer decimal string with no leading zeros: "2500" is $25.00 and "50" is fifty cents. A string rather than a number so no float rounding is ever applied.

        maxLength: 19, pattern: ^(0|[1-9]\d*)$

      - `currency: BetaCurrency`

        Uppercase ISO-4217 currency code. `USD` is the only currency currently supported; the accepted set is closed and grows only when a new currency is priced.

    - `output_tokens: optional number`

      Total output tokens generated across all turns.

      format: int64

    - `server_tool_use: optional BetaManagedAgentsServerToolUsage or null`

      Cumulative server-executed tool usage across all turns of this thread. Absent until server-tool tracking is available for the thread.

      - `web_fetch_requests: optional number`

        Number of server-executed web fetch requests.

        format: int32

      - `web_search_requests: optional number`

        Number of server-executed web search requests.

        format: int32

## Example

```bash
curl https://bedrock.$AWS_REGION.amazonaws.com/anthropic/v1/sessions/$SESSION_ID/threads/$THREAD_ID/archive \
    -X POST \
    -H 'anthropic-version: 2026-10-21' \
    -H 'anthropic-beta: managed-agents-2026-04-01' \
    --aws-sigv4 "aws:amz:$AWS_REGION:bedrock" \
    --user "$AWS_ACCESS_KEY_ID:$AWS_SECRET_ACCESS_KEY" \
    -H "x-amz-security-token: $AWS_SESSION_TOKEN"
```

### Response (200)

```json
{
  "id": "sthr_011CZkZVWa6oJjw1rgXZpnBt",
  "agent": {
    "id": "agent_011CZkYqphY8vELVzwCUpqiQ",
    "description": "A focused research subagent.",
    "mcp_servers": [],
    "model": {
      "id": "us.anthropic.claude-sonnet-5-5",
      "effort": {
        "type": "low"
      },
      "inference_geo": "inference_geo",
      "speed": "standard"
    },
    "name": "Researcher",
    "skills": [],
    "system": "You are a research subagent that gathers and summarises sources for the coordinating agent.",
    "tools": [
      {
        "configs": [],
        "default_config": {
          "enabled": true,
          "permission_policy": {
            "type": "always_ask"
          }
        },
        "type": "agent_toolset_20260401"
      }
    ],
    "type": "agent",
    "version": 1
  },
  "archived_at": null,
  "created_at": "2026-03-15T10:00:00Z",
  "parent_thread_id": null,
  "session_id": "sesn_011CZkZAtmR3yMPDzynEDxu7",
  "stats": {
    "active_seconds": 0,
    "duration_seconds": 0,
    "startup_seconds": 0
  },
  "status": "idle",
  "type": "session_thread",
  "updated_at": "2026-03-15T10:00:00Z",
  "usage": {
    "active_seconds": 0,
    "cache_creation": {
      "ephemeral_1h_input_tokens": 0,
      "ephemeral_5m_input_tokens": 0
    },
    "cache_read_input_tokens": 0,
    "input_tokens": 0,
    "list_cost": {
      "amount": "2500",
      "currency": "USD"
    },
    "output_tokens": 0,
    "server_tool_use": {
      "web_fetch_requests": 0,
      "web_search_requests": 3
    }
  }
}
```