---
title: Archive Session Thread
url: https://platform.claude.com/docs/en/api/beta/sessions/threads/archive
---

# Archive Session Thread

See the [Amazon Bedrock version](/docs/en/api/http/beta/bedrock/sessions/threads/archive.md) of this page.

**POST** `/v1/sessions/{session_id}/threads/{thread_id}/archive`

Archive Session Thread

## Path parameters

- `session_id: string`

- `thread_id: string`

## Headers

- `"anthropic-version": optional string`

  The version of the Claude API you want to use.

  Read more about versioning and our version history [here](https://platform.claude.com/docs/en/api/versioning?sdk=http).

- `"anthropic-beta": optional array of AnthropicBeta`

  This endpoint is in beta: requests must send `managed-agents-2026-04-01` in this header.

  - `string`

  - `"computer-use-2024-10-22"`

  - `"computer-use-2025-01-24"`

  - `"output-128k-2025-02-19"`

  - `"mcp-client-2025-04-04"`

  - `"mcp-client-2025-11-20"`

  - `"dev-full-thinking-2025-05-14"`

  - `"interleaved-thinking-2025-05-14"`

  - `"code-execution-2025-05-22"`

  - `"context-1m-2025-08-07"`

  - `"context-management-2025-06-27"`

  - `"model-context-window-exceeded-2025-08-26"`

  - `"fast-mode-2026-02-01"`

  - `"output-300k-2026-03-24"`

  - `"user-profiles-2026-03-24"`

  - `"user-profiles-2026-08-18"`

  - `"user-profiles-2026-09-04"`

  - `"advisor-tool-2026-03-01"`

  - `"managed-agents-2026-04-01"`

  - `"dreaming-2026-04-21"`

  - `"thinking-token-count-2026-05-13"`

  - `"server-side-fallback-2026-06-01"`

  - `"server-side-fallback-2026-07-01"`

  - `"fallback-credit-2026-06-01"`

  - `"fallback-credit-2026-07-01"`

  - `"agent-memory-2026-07-22"`

  - `"mid-conversation-tool-changes-2026-07-01"`

  - `"compact-2026-01-12"`

  - `"computer-use-2025-11-24"`

  - `"mcp-tunnels-2026-06-22"`

  - `"structured-outputs-2025-11-13"`

  - `"task-budgets-2026-03-13"`

  - `"thinking-display-updates-2026-08-18"`

  - `"mid-conversation-output-config-2026-07-01"`

  - `"thinking-binding-controls-2026-08-01"`

  - `"mid-conversation-system-clear-at-2026-08-21"`

  - `"compact-2026-09-04"`

  - `"inline-tools-2026-09-15"`

  - `"mcp-client-2026-09-15"`

  - `"ce-plugins-2026-09-01"`

  - `"spend-limit-reads-2026-09-26"`

  - `"telemetry-destinations-2026-08-11"`

  - `"webhooks-2026-10-07"`

  - `"admin-user-sign-out-2026-10-08"`

  - `"message-threads-2026-08-12"`

  - `"analytics-usage-cost-2026-08-24"`

  - `"experimental-claude-tag-2026-10-21"`

  - `"admin-ip-allowlist-2026-10-22"`

  - `"ce-claude-code-managed-settings-2026-10-06"`

  - `"ce-connectors-2026-09-16"`

  - `"ce-project-tags-2026-10-09"`

  - `"efs-2026-10-01"`

  - `"google-managed-data-controls-2026-09-01"`

  - `"mcp-client-2026-11-21"`

  - `"platform-efs-attestation-2026-11-05"`

  - `"resumption-2026-10-08"`

  - `"thinking-display-titles-2026-12-01"`

  - `"user-profiles-billing-2026-10-01"`

- `"anthropic-workspace-id": optional string`

  Optional header to select the Workspace for this request. The value is a Workspace ID (for example, `wrkspc_011CZkZaBF1tNoB5wlCeusgy`).

  Only needed for credentials that can act on more than one Workspace. A credential that belongs to a specific Workspace may omit it; if sent, it must match that Workspace.

## Returns

- `BetaManagedAgentsSessionThread object`

  An execution thread within a `session`. Each session has one primary thread plus zero or more child threads.

  - `type: "session_thread"`

  - `id: string`

    Unique identifier for this thread.

  - `agent: BetaManagedAgentsSessionThreadAgent or BetaManagedAgentsAdvisor or BetaManagedAgentsInlineAgent`

    Resolved agent definition for this thread. Snapshot of the agent at thread creation time.

    - `BetaManagedAgentsSessionThreadAgent object`

      Resolved `agent` definition for a single `session_thread`. Snapshot of the agent at thread creation time. The multiagent roster is not repeated here; read it from `Session.agent`.

      - `type: "agent"`

      - `id: string`

      - `description: string or null`

      - `execution_identity: BetaManagedAgentsExecutionIdentity`

        Execution principal snapshotted from the agent at session creation. Always present; `{"type": "service_account"}` when runs carry no customer-named principal.

        - `BetaManagedAgentsAWSRoleExecutionIdentity object`

          An AWS IAM role principal as returned in API responses.

          - `type: "aws_role"`

          - `role_arn: string`

            The IAM role's ARN.

        - `BetaManagedAgentsServiceAccountExecutionIdentity object`

          The Anthropic-managed service account as returned in API responses.

          - `type: "service_account"`

      - `mcp_servers: array of BetaManagedAgentsMCPServerURLDefinition`

        - `type: "url"`

        - `name: string`

        - `url: string`

      - `model: BetaManagedAgentsModelConfig`

        Model identifier and configuration.

        - `id: BetaManagedAgentsModel`

          The model that will power your agent.

          See [models](https://docs.anthropic.com/en/docs/models-overview) for additional details and options.

          - `"claude-opus-5-6"`

            Powerful intelligence for coding, knowledge work, and long-running agents

          - `"claude-sonnet-5-6"`

            Efficient model for coding and agents

          - `"claude-fable-5-2"`

            Built for the most ambitious work in coding, enterprise workflows, and the sciences

          - `"claude-haiku-5-5"`

            Fastest model for high-volume, real-time tasks

          - `"claude-sonnet-5-5"`

            Efficient model for coding and agents

          - `"claude-opus-5-5"`

            Powerful intelligence for coding, knowledge work, and long-running agents

          - `"claude-fable-5-1"`

            Frontier intelligence for ambitious tasks across coding, scientific discovery, and enterprise workflows

          - `"claude-sonnet-5"`

            Efficient model for coding and agents

          - `"claude-fable-5"`

            Next generation of intelligence for the hardest knowledge work and coding problems

          - `"claude-opus-5"`

            Powerful intelligence for long-running agents and coding

          - `"claude-opus-4-8"`

            Powerful intelligence for long-running agents and coding

          - `"claude-opus-4-7"`

            Powerful intelligence for long-running agents and coding

          - `"claude-opus-4-6"`

            Powerful intelligence for long-running agents and coding

          - `"claude-sonnet-4-6"`

            Best combination of speed and intelligence

          - `"claude-haiku-4-5"`

          - `"claude-haiku-4-5-20251001"`

          - `"claude-opus-4-5"`

            **Deprecated**: Will reach end-of-life on January 22, 2027. Please migrate to claude-opus-5-5. Visit https://docs.anthropic.com/en/docs/resources/model-deprecations for more information.

            Powerful intelligence for long-running agents and coding

          - `"claude-opus-4-5-20251101"`

            **Deprecated**: Will reach end-of-life on January 22, 2027. Please migrate to claude-opus-5-5. Visit https://docs.anthropic.com/en/docs/resources/model-deprecations for more information.

            Powerful intelligence for long-running agents and coding

          - `string`

        - `effort: optional BetaManagedAgentsEffortLow or BetaManagedAgentsEffortMedium or BetaManagedAgentsEffortHigh or 2 more`

          How hard Claude works on each inference call. One of `low`, `medium`, `high`, `xhigh`, `max`. Always present; resolved to the per-model default at save time when not supplied.

          - `BetaManagedAgentsEffortLow object`

            Low effort. Favors latency over reasoning depth.

            - `type: "low"`

          - `BetaManagedAgentsEffortMedium object`

            Medium effort. Balances latency and reasoning depth.

            - `type: "medium"`

          - `BetaManagedAgentsEffortHigh object`

            High effort. Favors reasoning depth.

            - `type: "high"`

          - `BetaManagedAgentsEffortXHigh object`

            Extra-high effort. Not all models accept this level.

            - `type: "xhigh"`

          - `BetaManagedAgentsEffortMax object`

            Maximum effort. Favors reasoning depth over latency.

            - `type: "max"`

        - `inference_geo: optional string`

          Geographic region for model inference. When unset, requests fall through to the workspace's default_inference_geo.

        - `speed: optional "standard" or "fast"`

          Inference speed mode. `fast` provides significantly faster output token generation at premium pricing. Defaults to `standard`. Not all models support `fast`; invalid combinations are rejected at create time.

          - `"standard"`

          - `"fast"`

      - `name: string`

      - `skills: array of BetaManagedAgentsAnthropicSkill or BetaManagedAgentsCustomSkill`

        - `BetaManagedAgentsAnthropicSkill object`

          A resolved Anthropic-managed skill.

          - `type: "anthropic"`

          - `skill_id: string`

          - `version: string`

        - `BetaManagedAgentsCustomSkill object`

          A resolved user-created custom skill.

          - `type: "custom"`

          - `skill_id: string`

          - `version: string`

      - `system: string or null`

      - `tools: array of BetaManagedAgentsAgentToolset20260401 or BetaManagedAgentsMCPToolset or BetaManagedAgentsCustomTool`

        - `BetaManagedAgentsAgentToolset20260401 object`

          - `type: "agent_toolset_20260401"`

          - `configs: array of BetaManagedAgentsAgentToolConfig`

            - `BetaManagedAgentsBashToolConfig object`

              Configuration for the bash tool.

              - `type: "bash"`

              - `enabled: boolean`

              - `name: "bash"`

              - `permission_policy: BetaManagedAgentsAlwaysAllowPolicy or BetaManagedAgentsAlwaysAskPolicy or BetaManagedAgentsAutoPolicy`

                Permission policy for tool execution.

                - `BetaManagedAgentsAlwaysAllowPolicy object`

                  Tool calls are automatically approved without user confirmation.

                  - `type: "always_allow"`

                - `BetaManagedAgentsAlwaysAskPolicy object`

                  Tool calls require user confirmation before execution.

                  - `type: "always_ask"`

                - `BetaManagedAgentsAutoPolicy object`

                  The server decides each tool call individually: it judges, from the tool, its input, and the session content so far, whether the call is safe to execute or high-risk, and evaluates it to allow when judged safe and to deny when judged high-risk. A call the server cannot reach a judgement on evaluates to ask, or for some causes to deny, for example when the organization is out of credits or has reached a spend limit.

                  - `type: "auto"`

            - `BetaManagedAgentsEditToolConfig object`

              Configuration for the edit tool.

              - `type: "edit"`

              - `enabled: boolean`

              - `name: "edit"`

              - `permission_policy: BetaManagedAgentsAlwaysAllowPolicy or BetaManagedAgentsAlwaysAskPolicy or BetaManagedAgentsAutoPolicy`

                Permission policy for tool execution.

                - `BetaManagedAgentsAlwaysAllowPolicy object`

                  Tool calls are automatically approved without user confirmation.

                - `BetaManagedAgentsAlwaysAskPolicy object`

                  Tool calls require user confirmation before execution.

                - `BetaManagedAgentsAutoPolicy object`

                  The server decides each tool call individually: it judges, from the tool, its input, and the session content so far, whether the call is safe to execute or high-risk, and evaluates it to allow when judged safe and to deny when judged high-risk. A call the server cannot reach a judgement on evaluates to ask, or for some causes to deny, for example when the organization is out of credits or has reached a spend limit.

            - `BetaManagedAgentsReadToolConfig object`

              Configuration for the read tool.

              - `type: "read"`

              - `enabled: boolean`

              - `name: "read"`

              - `permission_policy: BetaManagedAgentsAlwaysAllowPolicy or BetaManagedAgentsAlwaysAskPolicy or BetaManagedAgentsAutoPolicy`

                Permission policy for tool execution.

                - `BetaManagedAgentsAlwaysAllowPolicy object`

                  Tool calls are automatically approved without user confirmation.

                - `BetaManagedAgentsAlwaysAskPolicy object`

                  Tool calls require user confirmation before execution.

                - `BetaManagedAgentsAutoPolicy object`

                  The server decides each tool call individually: it judges, from the tool, its input, and the session content so far, whether the call is safe to execute or high-risk, and evaluates it to allow when judged safe and to deny when judged high-risk. A call the server cannot reach a judgement on evaluates to ask, or for some causes to deny, for example when the organization is out of credits or has reached a spend limit.

            - `BetaManagedAgentsWriteToolConfig object`

              Configuration for the write tool.

              - `type: "write"`

              - `enabled: boolean`

              - `name: "write"`

              - `permission_policy: BetaManagedAgentsAlwaysAllowPolicy or BetaManagedAgentsAlwaysAskPolicy or BetaManagedAgentsAutoPolicy`

                Permission policy for tool execution.

                - `BetaManagedAgentsAlwaysAllowPolicy object`

                  Tool calls are automatically approved without user confirmation.

                - `BetaManagedAgentsAlwaysAskPolicy object`

                  Tool calls require user confirmation before execution.

                - `BetaManagedAgentsAutoPolicy object`

                  The server decides each tool call individually: it judges, from the tool, its input, and the session content so far, whether the call is safe to execute or high-risk, and evaluates it to allow when judged safe and to deny when judged high-risk. A call the server cannot reach a judgement on evaluates to ask, or for some causes to deny, for example when the organization is out of credits or has reached a spend limit.

            - `BetaManagedAgentsGlobToolConfig object`

              Configuration for the glob tool.

              - `type: "glob"`

              - `enabled: boolean`

              - `name: "glob"`

              - `permission_policy: BetaManagedAgentsAlwaysAllowPolicy or BetaManagedAgentsAlwaysAskPolicy or BetaManagedAgentsAutoPolicy`

                Permission policy for tool execution.

                - `BetaManagedAgentsAlwaysAllowPolicy object`

                  Tool calls are automatically approved without user confirmation.

                - `BetaManagedAgentsAlwaysAskPolicy object`

                  Tool calls require user confirmation before execution.

                - `BetaManagedAgentsAutoPolicy object`

                  The server decides each tool call individually: it judges, from the tool, its input, and the session content so far, whether the call is safe to execute or high-risk, and evaluates it to allow when judged safe and to deny when judged high-risk. A call the server cannot reach a judgement on evaluates to ask, or for some causes to deny, for example when the organization is out of credits or has reached a spend limit.

            - `BetaManagedAgentsGrepToolConfig object`

              Configuration for the grep tool.

              - `type: "grep"`

              - `enabled: boolean`

              - `name: "grep"`

              - `permission_policy: BetaManagedAgentsAlwaysAllowPolicy or BetaManagedAgentsAlwaysAskPolicy or BetaManagedAgentsAutoPolicy`

                Permission policy for tool execution.

                - `BetaManagedAgentsAlwaysAllowPolicy object`

                  Tool calls are automatically approved without user confirmation.

                - `BetaManagedAgentsAlwaysAskPolicy object`

                  Tool calls require user confirmation before execution.

                - `BetaManagedAgentsAutoPolicy object`

                  The server decides each tool call individually: it judges, from the tool, its input, and the session content so far, whether the call is safe to execute or high-risk, and evaluates it to allow when judged safe and to deny when judged high-risk. A call the server cannot reach a judgement on evaluates to ask, or for some causes to deny, for example when the organization is out of credits or has reached a spend limit.

            - `BetaManagedAgentsWebFetchToolConfig object`

              Configuration for the web_fetch tool.

              - `type: "web_fetch"`

              - `enabled: boolean`

              - `name: "web_fetch"`

              - `permission_policy: BetaManagedAgentsAlwaysAllowPolicy or BetaManagedAgentsAlwaysAskPolicy or BetaManagedAgentsAutoPolicy`

                Permission policy for tool execution.

                - `BetaManagedAgentsAlwaysAllowPolicy object`

                  Tool calls are automatically approved without user confirmation.

                - `BetaManagedAgentsAlwaysAskPolicy object`

                  Tool calls require user confirmation before execution.

                - `BetaManagedAgentsAutoPolicy object`

                  The server decides each tool call individually: it judges, from the tool, its input, and the session content so far, whether the call is safe to execute or high-risk, and evaluates it to allow when judged safe and to deny when judged high-risk. A call the server cannot reach a judgement on evaluates to ask, or for some causes to deny, for example when the organization is out of credits or has reached a spend limit.

              - `url_sources: BetaManagedAgentsWebFetchURLSources or null`

                Which sources contribute URLs the tool may fetch, always in the object form. Null when not set, which allows every source.

                - `client_tool_results: BetaManagedAgentsWebFetchURLSourceToolFilter or null`

                  Which custom tools' results contribute URLs that may be fetched. Null when not set, which allows every custom tool's results.

                  - `BetaManagedAgentsWebFetchURLSourceAll object`

                    Every URL from this source may be fetched. This is the default.

                    - `type: "all"`

                  - `BetaManagedAgentsWebFetchURLSourceNone object`

                    This source contributes no URLs that may be fetched.

                    - `type: "none"`

                  - `BetaManagedAgentsWebFetchURLSourceOnly object`

                    Only the named tools' results contribute URLs that may be fetched.

                    - `type: "only"`

                    - `tools: array of BetaManagedAgentsWebFetchURLSourceToolReference`

                      The tools whose results contribute. Between 1 and 128 entries, each with a different name. An empty list is rejected; use "none" to allow no tool's results.

                      - `type: "tool_reference"`

                        Must be "tool_reference".

                      - `name: string`

                        Name of the tool. Compared exactly, so upper and lower case letters are different.

                        minLength: 1, maxLength: 128

                  - `BetaManagedAgentsWebFetchURLSourceExcept object`

                    Every tool's results contribute URLs that may be fetched, except the named tools' results.

                    - `type: "except"`

                    - `tools: array of BetaManagedAgentsWebFetchURLSourceToolReference`

                      The tools whose results do not contribute. Between 1 and 128 entries, each with a different name. An empty list is rejected; use "all" to leave out no tool's results.

                      - `type: "tool_reference"`

                        Must be "tool_reference".

                      - `name: string`

                        Name of the tool. Compared exactly, so upper and lower case letters are different.

                        minLength: 1, maxLength: 128

                - `server_tool_results: BetaManagedAgentsWebFetchURLSourceToolFilter or null`

                  Which of the web_search and web_fetch tools' results contribute URLs that may be fetched. Null when not set, which allows both.

                - `user_input: BetaManagedAgentsWebFetchURLSourceUserInput or null`

                  Whether URLs in the text of user messages may be fetched. Null when not set, which allows them.

                  - `BetaManagedAgentsWebFetchURLSourceAll object`

                    Every URL from this source may be fetched. This is the default.

                  - `BetaManagedAgentsWebFetchURLSourceNone object`

                    This source contributes no URLs that may be fetched.

              - `allowed_domains: optional array of string`

              - `blocked_domains: optional array of string`

              - `max_content_tokens: optional number or null`

                format: int32

            - `BetaManagedAgentsWebSearchToolConfig object`

              Configuration for the web_search tool.

              - `type: "web_search"`

              - `enabled: boolean`

              - `name: "web_search"`

              - `permission_policy: BetaManagedAgentsAlwaysAllowPolicy or BetaManagedAgentsAlwaysAskPolicy or BetaManagedAgentsAutoPolicy`

                Permission policy for tool execution.

                - `BetaManagedAgentsAlwaysAllowPolicy object`

                  Tool calls are automatically approved without user confirmation.

                - `BetaManagedAgentsAlwaysAskPolicy object`

                  Tool calls require user confirmation before execution.

                - `BetaManagedAgentsAutoPolicy object`

                  The server decides each tool call individually: it judges, from the tool, its input, and the session content so far, whether the call is safe to execute or high-risk, and evaluates it to allow when judged safe and to deny when judged high-risk. A call the server cannot reach a judgement on evaluates to ask, or for some causes to deny, for example when the organization is out of credits or has reached a spend limit.

              - `allowed_domains: optional array of string`

              - `blocked_domains: optional array of string`

              - `user_location: optional BetaManagedAgentsUserLocation or null`

                Approximate user location for search result localization.

                - `type: "approximate"`

                  Location precision. Only "approximate" is supported.

                - `city: optional string or null`

                  City name.

                  minLength: 1, maxLength: 255

                - `country: optional string or null`

                  Two-letter ISO 3166-1 country code, uppercase.

                  pattern: ^[A-Z]{2}$

                - `region: optional string or null`

                  Region or state name.

                  minLength: 1, maxLength: 255

                - `timezone: optional string or null`

                  IANA timezone identifier, e.g. "America/Los_Angeles".

                  minLength: 1, maxLength: 255

          - `default_config: BetaManagedAgentsAgentToolsetDefaultConfig`

            Resolved default configuration for agent tools.

            - `enabled: boolean`

            - `permission_policy: BetaManagedAgentsAlwaysAllowPolicy or BetaManagedAgentsAlwaysAskPolicy or BetaManagedAgentsAutoPolicy`

              Permission policy for tool execution.

              - `BetaManagedAgentsAlwaysAllowPolicy object`

                Tool calls are automatically approved without user confirmation.

              - `BetaManagedAgentsAlwaysAskPolicy object`

                Tool calls require user confirmation before execution.

              - `BetaManagedAgentsAutoPolicy object`

                The server decides each tool call individually: it judges, from the tool, its input, and the session content so far, whether the call is safe to execute or high-risk, and evaluates it to allow when judged safe and to deny when judged high-risk. A call the server cannot reach a judgement on evaluates to ask, or for some causes to deny, for example when the organization is out of credits or has reached a spend limit.

        - `BetaManagedAgentsMCPToolset object`

          - `type: "mcp_toolset"`

          - `configs: array of BetaManagedAgentsMCPToolConfig`

            - `enabled: boolean`

            - `name: string`

            - `permission_policy: BetaManagedAgentsAlwaysAllowPolicy or BetaManagedAgentsAlwaysAskPolicy or BetaManagedAgentsAutoPolicy`

              Permission policy for tool execution.

              - `BetaManagedAgentsAlwaysAllowPolicy object`

                Tool calls are automatically approved without user confirmation.

              - `BetaManagedAgentsAlwaysAskPolicy object`

                Tool calls require user confirmation before execution.

              - `BetaManagedAgentsAutoPolicy object`

                The server decides each tool call individually: it judges, from the tool, its input, and the session content so far, whether the call is safe to execute or high-risk, and evaluates it to allow when judged safe and to deny when judged high-risk. A call the server cannot reach a judgement on evaluates to ask, or for some causes to deny, for example when the organization is out of credits or has reached a spend limit.

          - `default_config: BetaManagedAgentsMCPToolsetDefaultConfig`

            Resolved default configuration for all tools from an MCP server.

            - `enabled: boolean`

            - `permission_policy: BetaManagedAgentsAlwaysAllowPolicy or BetaManagedAgentsAlwaysAskPolicy or BetaManagedAgentsAutoPolicy`

              Permission policy for tool execution.

              - `BetaManagedAgentsAlwaysAllowPolicy object`

                Tool calls are automatically approved without user confirmation.

              - `BetaManagedAgentsAlwaysAskPolicy object`

                Tool calls require user confirmation before execution.

              - `BetaManagedAgentsAutoPolicy object`

                The server decides each tool call individually: it judges, from the tool, its input, and the session content so far, whether the call is safe to execute or high-risk, and evaluates it to allow when judged safe and to deny when judged high-risk. A call the server cannot reach a judgement on evaluates to ask, or for some causes to deny, for example when the organization is out of credits or has reached a spend limit.

          - `mcp_server_name: string`

        - `BetaManagedAgentsCustomTool object`

          A custom tool as returned in API responses.

          - `type: "custom"`

          - `description: string`

          - `input_schema: BetaManagedAgentsCustomToolInputSchema`

            JSON Schema for custom tool input parameters.

            - `type: "object"`

            - `properties: optional map[unknown] or null`

            - `required: optional array of string or null`

          - `name: string`

          - `permission_policy: optional BetaManagedAgentsAlwaysAllowPolicy or BetaManagedAgentsAlwaysAskPolicy or BetaManagedAgentsAutoPolicy`

            Permission policy for this tool. Can be absent when none was set, which means always_allow.

            - `BetaManagedAgentsAlwaysAllowPolicy object`

              Tool calls are automatically approved without user confirmation.

            - `BetaManagedAgentsAlwaysAskPolicy object`

              Tool calls require user confirmation before execution.

            - `BetaManagedAgentsAutoPolicy object`

              The server decides each tool call individually: it judges, from the tool, its input, and the session content so far, whether the call is safe to execute or high-risk, and evaluates it to allow when judged safe and to deny when judged high-risk. A call the server cannot reach a judgement on evaluates to ask, or for some causes to deny, for example when the organization is out of credits or has reached a spend limit.

      - `version: number`

        format: int32

    - `BetaManagedAgentsAdvisor object`

      Platform advisor roster entry: a model the session's primary thread may consult mid-turn.

      - `type: "advisor"`

      - `model: string`

        The advisor model id.

    - `BetaManagedAgentsInlineAgent object`

      An agent that has no Agent resource, and so no `id` or `version`. It is defined inline, in a workflow run's plan or when a session thread is spawned, and is not saved.

      - `type: "inline"`

      - `description: string or null`

      - `execution_identity: BetaManagedAgentsExecutionIdentity`

        The session's execution principal.

      - `mcp_servers: array of BetaManagedAgentsMCPServerURLDefinition`

        - `type: "url"`

        - `name: string`

        - `url: string`

      - `model: BetaManagedAgentsModelConfig`

        Model identifier and configuration.

      - `name: string`

        The name that the agent's definition gave, or one that the server assigned.

      - `skills: array of BetaManagedAgentsAnthropicSkill or BetaManagedAgentsCustomSkill`

        - `BetaManagedAgentsAnthropicSkill object`

          A resolved Anthropic-managed skill.

        - `BetaManagedAgentsCustomSkill object`

          A resolved user-created custom skill.

      - `system: string or null`

      - `tools: array of BetaManagedAgentsAgentToolset20260401 or BetaManagedAgentsMCPToolset or BetaManagedAgentsCustomTool`

        - `BetaManagedAgentsAgentToolset20260401 object`

        - `BetaManagedAgentsMCPToolset object`

        - `BetaManagedAgentsCustomTool object`

          A custom tool as returned in API responses.

  - `archived_at: string or null`

    When the thread was archived. Null if not archived.

    format: date-time

  - `created_at: string`

    When the thread was created.

    format: date-time

  - `parent_thread_id: string or null`

    Parent thread that spawned this thread. Null for the primary thread.

  - `session_id: string`

    The session this thread belongs to.

  - `stats: BetaManagedAgentsSessionThreadStats or null`

    Timing statistics for this thread. Null until the thread's first status transition.

    - `active_seconds: optional number`

      Cumulative time in seconds the thread spent actively running. Excludes idle time.

      format: double

    - `duration_seconds: optional number`

      Elapsed time since thread creation in seconds. For archived threads, frozen at the final update.

      format: double

    - `startup_seconds: optional number`

      Time in seconds for the thread to begin running. Zero for child threads, which start immediately.

      format: double

  - `status: BetaManagedAgentsSessionThreadStatus`

    Current execution status of the thread.

    - `"running"`

    - `"idle"`

    - `"rescheduling"`

    - `"terminated"`

  - `updated_at: string`

    When the thread was last updated.

    format: date-time

  - `usage: BetaManagedAgentsSessionThreadUsage or null`

    Cumulative token usage for this thread. Null until the thread's first idle transition.

    - `active_seconds: optional number`

      Cumulative time in seconds this thread spent in running status. Equal to `stats.active_seconds`; surfaced here so a thread's usage carries every quantity its cost is priced on.

      format: double

    - `cache_creation: optional BetaManagedAgentsCacheCreationUsage`

      Tokens used to create prompt cache entries, broken down by cache TTL.

      - `ephemeral_1h_input_tokens: optional number`

        Tokens used to create 1-hour ephemeral cache entries.

        format: int64

      - `ephemeral_5m_input_tokens: optional number`

        Tokens used to create 5-minute ephemeral cache entries.

        format: int64

    - `cache_read_input_tokens: optional number`

      Total tokens read from prompt cache.

      format: int64

    - `input_tokens: optional number`

      Total input tokens consumed across all turns.

      format: int64

    - `list_cost: optional BetaMonetaryAmount or null`

      Cumulative list cost of this thread across all turns, priced at public list rates. Absent until cost tracking is available for the thread. Each figure is rounded to the nearest cent independently and the session's aggregate `usage.list_cost` additionally includes session runtime, so per-thread costs do not sum exactly to the session figure; the session figure is authoritative and is what a budget is enforced against.

      - `amount: string`

        Amount in minor units of the currency, as an integer decimal string with no leading zeros: "2500" is $25.00 and "50" is fifty cents. A string rather than a number so no float rounding is ever applied.

        maxLength: 19, pattern: ^(0|[1-9]\d*)$

      - `currency: BetaCurrency`

        Uppercase ISO-4217 currency code. `USD` is the only currency currently supported; the accepted set is closed and grows only when a new currency is priced.

    - `output_tokens: optional number`

      Total output tokens generated across all turns.

      format: int64

    - `server_tool_use: optional BetaManagedAgentsServerToolUsage or null`

      Cumulative server-executed tool usage across all turns of this thread. Absent until server-tool tracking is available for the thread.

      - `web_fetch_requests: optional number`

        Number of server-executed web fetch requests.

        format: int32

      - `web_search_requests: optional number`

        Number of server-executed web search requests.

        format: int32

  - `workflow_run_id: string or null`

    Identifier of the workflow run that created the thread, or `null` for any other thread.

## Example

```bash
curl https://api.anthropic.com/v1/sessions/$SESSION_ID/threads/$THREAD_ID/archive \
    -X POST \
    -H 'Content-Length: 0' \
    -H 'anthropic-version: 2026-10-21' \
    -H 'anthropic-beta: managed-agents-2026-04-01' \
    -H "Authorization: Bearer $ANTHROPIC_API_KEY"
```

### Response (200)

```json
{
  "id": "sthr_011CZkZVWa6oJjw1rgXZpnBt",
  "agent": {
    "id": "agent_011CZkYqphY8vELVzwCUpqiQ",
    "description": "A focused research subagent.",
    "execution_identity": {
      "type": "service_account"
    },
    "mcp_servers": [],
    "model": {
      "id": "claude-opus-5-5",
      "effort": {
        "type": "low"
      },
      "inference_geo": "inference_geo",
      "speed": "standard"
    },
    "name": "Researcher",
    "skills": [],
    "system": "You are a research subagent that gathers and summarises sources for the coordinating agent.",
    "tools": [
      {
        "configs": [],
        "default_config": {
          "enabled": true,
          "permission_policy": {
            "type": "always_ask"
          }
        },
        "type": "agent_toolset_20260401"
      }
    ],
    "type": "agent",
    "version": 1
  },
  "archived_at": null,
  "created_at": "2026-03-15T10:00:00Z",
  "parent_thread_id": null,
  "session_id": "sesn_011CZkZAtmR3yMPDzynEDxu7",
  "stats": {
    "active_seconds": 0,
    "duration_seconds": 0,
    "startup_seconds": 0
  },
  "status": "idle",
  "type": "session_thread",
  "updated_at": "2026-03-15T10:00:00Z",
  "usage": {
    "active_seconds": 0,
    "cache_creation": {
      "ephemeral_1h_input_tokens": 0,
      "ephemeral_5m_input_tokens": 0
    },
    "cache_read_input_tokens": 0,
    "input_tokens": 0,
    "list_cost": {
      "amount": "2500",
      "currency": "USD"
    },
    "output_tokens": 0,
    "server_tool_use": {
      "web_fetch_requests": 0,
      "web_search_requests": 3
    }
  },
  "workflow_run_id": null
}
```

## Example (Claude Platform on AWS)

```bash
curl https://aws-external-anthropic.$AWS_REGION.api.aws/v1/sessions/$SESSION_ID/threads/$THREAD_ID/archive \
    -X POST \
    -H 'anthropic-version: 2026-10-21' \
    -H 'anthropic-beta: managed-agents-2026-04-01' \
    --aws-sigv4 "aws:amz:$AWS_REGION:aws-external-anthropic" \
    --user "$AWS_ACCESS_KEY_ID:$AWS_SECRET_ACCESS_KEY" \
    -H "x-amz-security-token: $AWS_SESSION_TOKEN" \
    -H "anthropic-workspace-id: $ANTHROPIC_AWS_WORKSPACE_ID"
```

## Example (Google Cloud, Anthropic managed)

```bash
curl https://claude.googleapis.com/v1/projects/$ANTHROPIC_GOOGLE_CLOUD_PROJECT/locations/global/workspaces/$ANTHROPIC_GOOGLE_CLOUD_WORKSPACE_ID/invoke/v1/sessions/$SESSION_ID/threads/$THREAD_ID/archive \
    -X POST \
    -H 'Content-Length: 0' \
    -H 'anthropic-version: 2026-10-21' \
    -H 'anthropic-beta: managed-agents-2026-04-01' \
    -H "Authorization: Bearer $(gcloud auth application-default print-access-token)"
```