---
title: Archive Tunnel
url: https://platform.claude.com/docs/en/api/beta/tunnels/archive
---

# Archive Tunnel

**POST** `/v1/tunnels/{tunnel_id}/archive`

The Tunnels API is in research preview. It requires the `anthropic-beta: mcp-tunnels-2026-06-22` header and may change without a deprecation period. It supersedes the Admin API endpoints at `/v1/organizations/tunnels`, which remain available during a migration window.

Archives a tunnel. Archival is irreversible: every non-archived certificate on the tunnel is archived in the same operation, the hostname is retired and never re-allocated, and the tunnel token is invalidated. Retrying against an already-archived tunnel changes nothing and returns the tunnel.

## Path parameters

- `tunnel_id: string`

  ID of the tunnel (`tnl_...`).

## Headers

- `"anthropic-version": optional string`

  The version of the Claude API you want to use.

  Read more about versioning and our version history [here](https://platform.claude.com/docs/en/api/versioning?sdk=http).

- `"anthropic-beta": optional array of AnthropicBeta`

  This endpoint is in beta: requests must send `mcp-tunnels-2026-06-22` in this header.

  - `string`

  - `"computer-use-2024-10-22"`

  - `"computer-use-2025-01-24"`

  - `"output-128k-2025-02-19"`

  - `"mcp-client-2025-04-04"`

  - `"mcp-client-2025-11-20"`

  - `"dev-full-thinking-2025-05-14"`

  - `"interleaved-thinking-2025-05-14"`

  - `"code-execution-2025-05-22"`

  - `"context-1m-2025-08-07"`

  - `"context-management-2025-06-27"`

  - `"model-context-window-exceeded-2025-08-26"`

  - `"fast-mode-2026-02-01"`

  - `"output-300k-2026-03-24"`

  - `"user-profiles-2026-03-24"`

  - `"user-profiles-2026-08-18"`

  - `"user-profiles-2026-09-04"`

  - `"advisor-tool-2026-03-01"`

  - `"managed-agents-2026-04-01"`

  - `"dreaming-2026-04-21"`

  - `"thinking-token-count-2026-05-13"`

  - `"server-side-fallback-2026-06-01"`

  - `"server-side-fallback-2026-07-01"`

  - `"fallback-credit-2026-06-01"`

  - `"fallback-credit-2026-07-01"`

  - `"agent-memory-2026-07-22"`

  - `"mid-conversation-tool-changes-2026-07-01"`

  - `"compact-2026-01-12"`

  - `"computer-use-2025-11-24"`

  - `"mcp-tunnels-2026-06-22"`

  - `"structured-outputs-2025-11-13"`

  - `"task-budgets-2026-03-13"`

  - `"thinking-display-updates-2026-08-18"`

  - `"mid-conversation-output-config-2026-07-01"`

  - `"thinking-binding-controls-2026-08-01"`

  - `"mid-conversation-system-clear-at-2026-08-21"`

  - `"compact-2026-09-04"`

  - `"inline-tools-2026-09-15"`

  - `"mcp-client-2026-09-15"`

  - `"ce-plugins-2026-09-01"`

  - `"spend-limit-reads-2026-09-26"`

  - `"telemetry-destinations-2026-08-11"`

  - `"webhooks-2026-10-07"`

  - `"admin-user-sign-out-2026-10-08"`

  - `"message-threads-2026-08-12"`

  - `"analytics-usage-cost-2026-08-24"`

  - `"experimental-claude-tag-2026-10-21"`

  - `"admin-ip-allowlist-2026-10-22"`

  - `"ce-claude-code-managed-settings-2026-10-06"`

  - `"ce-connectors-2026-09-16"`

  - `"ce-project-tags-2026-10-09"`

  - `"efs-2026-10-01"`

  - `"google-managed-data-controls-2026-09-01"`

  - `"mcp-client-2026-11-21"`

  - `"platform-efs-attestation-2026-11-05"`

  - `"resumption-2026-10-08"`

  - `"thinking-display-titles-2026-12-01"`

  - `"user-profiles-billing-2026-10-01"`

- `"anthropic-workspace-id": optional string`

  Optional header to select the Workspace for this request. The value is a Workspace ID (for example, `wrkspc_011CZkZaBF1tNoB5wlCeusgy`).

  Only needed for credentials that can act on more than one Workspace. A credential that belongs to a specific Workspace may omit it; if sent, it must match that Workspace.

## Returns

- `BetaTunnel object`

  An MCP tunnel.

  - `type: "tunnel"`

  - `id: string`

    Unique identifier for the tunnel, prefixed with `tnl_`.

  - `archived_at: string or null`

    RFC 3339 datetime string indicating when the tunnel was archived. Null if it is not archived.

    format: date-time

  - `created_at: string`

    RFC 3339 datetime string indicating when the tunnel was created.

    format: date-time

  - `display_name: string or null`

    Human-readable name for the tunnel (1-255 characters). Null if unset or withheld.

  - `domain: string`

    Anthropic-assigned hostname for the tunnel. MCP server URLs whose host is a subdomain of this value are routed through the tunnel. Globally unique and never reused, even after the tunnel is archived.

## Example

```bash
curl https://api.anthropic.com/v1/tunnels/$TUNNEL_ID/archive \
    -X POST \
    -H 'Content-Length: 0' \
    -H 'anthropic-version: 2026-10-21' \
    -H 'anthropic-beta: mcp-tunnels-2026-06-22' \
    -H "Authorization: Bearer $ANTHROPIC_API_KEY"
```

### Response (200)

```json
{
  "id": "id",
  "archived_at": "2019-12-27T18:11:19.117Z",
  "created_at": "2019-12-27T18:11:19.117Z",
  "display_name": "display_name",
  "domain": "domain",
  "type": "tunnel"
}
```