---
title: Archive Tunnel
url: https://platform.claude.com/docs/en/api/beta/organization/mcp_tunnels/archive
---

# Archive Tunnel

**POST** `/v1/organizations/tunnels/{tunnel_id}/archive`

**Deprecated**

**Deprecated.** This Admin API endpoint is superseded by `/v1/tunnels` on the Claude API and will be removed after a migration window. New integrations should use [`/v1/tunnels`](https://platform.claude.com/docs/en/api/beta/tunnels?sdk=http) with the `anthropic-beta: mcp-tunnels-2026-06-22` header and a WIF token carrying the `workspace:manage_tunnels` scope. Existing integrations continue to work with the `mcp-tunnels-2026-05-19` header and `org:manage_tunnels` scope during the migration window.

Archive a tunnel. Archival is irreversible.

Every non-archived certificate on the tunnel is archived in the same
operation, the hostname is retired and never re-allocated, and the
tunnel token is invalidated. Retrying against an already-archived
tunnel changes nothing and returns the tunnel.

## Path parameters

- `tunnel_id: string`

  ID of the Tunnel.

## Headers

- `"anthropic-version": optional string`

  The version of the Claude API you want to use.

  Read more about versioning and our version history [here](https://platform.claude.com/docs/en/api/versioning?sdk=http).

- `"anthropic-beta": array of AnthropicBeta`

  This endpoint is in beta: requests must send `mcp-tunnels-2026-05-19` in this header.

  - `string`

  - `"computer-use-2024-10-22"`

  - `"computer-use-2025-01-24"`

  - `"output-128k-2025-02-19"`

  - `"mcp-client-2025-04-04"`

  - `"mcp-client-2025-11-20"`

  - `"dev-full-thinking-2025-05-14"`

  - `"interleaved-thinking-2025-05-14"`

  - `"code-execution-2025-05-22"`

  - `"context-1m-2025-08-07"`

  - `"context-management-2025-06-27"`

  - `"model-context-window-exceeded-2025-08-26"`

  - `"fast-mode-2026-02-01"`

  - `"output-300k-2026-03-24"`

  - `"user-profiles-2026-03-24"`

  - `"user-profiles-2026-08-18"`

  - `"user-profiles-2026-09-04"`

  - `"advisor-tool-2026-03-01"`

  - `"managed-agents-2026-04-01"`

  - `"dreaming-2026-04-21"`

  - `"thinking-token-count-2026-05-13"`

  - `"server-side-fallback-2026-06-01"`

  - `"server-side-fallback-2026-07-01"`

  - `"fallback-credit-2026-06-01"`

  - `"fallback-credit-2026-07-01"`

  - `"agent-memory-2026-07-22"`

  - `"mid-conversation-tool-changes-2026-07-01"`

  - `"compact-2026-01-12"`

  - `"computer-use-2025-11-24"`

  - `"mcp-tunnels-2026-06-22"`

  - `"structured-outputs-2025-11-13"`

  - `"task-budgets-2026-03-13"`

  - `"thinking-display-updates-2026-08-18"`

  - `"mid-conversation-output-config-2026-07-01"`

  - `"thinking-binding-controls-2026-08-01"`

  - `"mid-conversation-system-clear-at-2026-08-21"`

  - `"compact-2026-09-04"`

  - `"inline-tools-2026-09-15"`

  - `"mcp-client-2026-09-15"`

  - `"ce-plugins-2026-09-01"`

  - `"spend-limit-reads-2026-09-26"`

  - `"telemetry-destinations-2026-08-11"`

  - `"webhooks-2026-10-07"`

  - `"admin-user-sign-out-2026-10-08"`

  - `"message-threads-2026-08-12"`

  - `"analytics-usage-cost-2026-08-24"`

  - `"experimental-claude-tag-2026-10-21"`

  - `"admin-ip-allowlist-2026-10-22"`

  - `"ce-claude-code-managed-settings-2026-10-06"`

  - `"ce-connectors-2026-09-16"`

  - `"ce-project-tags-2026-10-09"`

  - `"efs-2026-10-01"`

  - `"google-managed-data-controls-2026-09-01"`

  - `"mcp-client-2026-11-21"`

  - `"platform-efs-attestation-2026-11-05"`

  - `"resumption-2026-10-08"`

  - `"thinking-display-titles-2026-12-01"`

  - `"user-profiles-billing-2026-10-01"`

## Returns

- `BetaOrganizationTunnel object`

  - `type: "tunnel"`

    Object type. Always `tunnel` for Tunnels.

    default: tunnel

  - `id: string`

    ID of the Tunnel.

  - `archived_at: string or null`

    RFC 3339 datetime string indicating when the Tunnel was archived, or
    `null` if it is not archived.

    format: date-time

  - `created_at: string`

    RFC 3339 datetime string indicating when the Tunnel was created.

    format: date-time

  - `display_name: string or null`

    Human-readable name for the Tunnel (1–255 characters), or `null` if unset or
    withheld.

  - `domain: string`

    Anthropic-assigned hostname for the Tunnel. MCP server URLs whose host is a
    subdomain of this value are routed through the Tunnel. Globally unique and
    never reused, even after the Tunnel is archived.

  - `workspace_id: string or null`

    ID of the Workspace this Tunnel belongs to. May be `null` for a Tunnel in
    the default Workspace. A Tunnel never moves to another Workspace.

## Errors

Any method can also return the general [HTTP errors](https://platform.claude.com/docs/en/api/errors?sdk=http).

Each code below is the value of `error.details.error_code` in the response body.

- `sandbox_egress_restricted` (HTTP status 403)

  The request came from a Claude sandbox with restricted network access, which is not allowed to make this request. Send it from outside the sandbox, or from a sandbox with unrestricted network access.

## Example

```bash
curl https://api.anthropic.com/v1/organizations/tunnels/$TUNNEL_ID/archive \
    -X POST \
    -H 'Content-Length: 0' \
    -H 'anthropic-version: 2026-10-21' \
    -H 'anthropic-beta: mcp-tunnels-2026-05-19' \
    -H "Authorization: Bearer $ANTHROPIC_API_KEY"
```

### Response (200)

```json
{
  "id": "tnl_01Hx9Kp2RtQvMn3sWbYdLcF8",
  "archived_at": "2024-11-01T23:59:27.427722Z",
  "created_at": "2024-10-30T23:58:27.427722Z",
  "display_name": "Production",
  "domain": "a1b2c3d4.tunnel.anthropic.com",
  "type": "tunnel",
  "workspace_id": "wrkspc_01AbCdEfGhJkLmNpQrStUvWx"
}
```