---
title: Archive Tunnel Certificate
url: https://platform.claude.com/docs/en/api/beta/tunnels/certificates/archive
---

# Archive Tunnel Certificate

**POST** `/v1/tunnels/{tunnel_id}/certificates/{certificate_id}/archive`

The Tunnels API is in research preview. It requires the `anthropic-beta: mcp-tunnels-2026-06-22` header and may change without a deprecation period. It supersedes the Admin API endpoints at `/v1/organizations/tunnels`, which remain available during a migration window.

Archives a tunnel certificate, removing it from the set Anthropic trusts for the tunnel. The certificate record is retained. Archiving the last non-archived certificate is permitted; the tunnel rejects MCP traffic until a new certificate is added.

## Path parameters

- `tunnel_id: string`

  ID of the tunnel (`tnl_...`).

- `certificate_id: string`

  ID of the certificate to archive (`tcrt_...`).

## Headers

- `"anthropic-version": optional string`

  The version of the Claude API you want to use.

  Read more about versioning and our version history [here](https://platform.claude.com/docs/en/api/versioning?sdk=http).

- `"anthropic-beta": optional array of AnthropicBeta`

  This endpoint is in beta: requests must send `mcp-tunnels-2026-06-22` in this header.

  - `string`

  - `"computer-use-2024-10-22"`

  - `"computer-use-2025-01-24"`

  - `"output-128k-2025-02-19"`

  - `"mcp-client-2025-04-04"`

  - `"mcp-client-2025-11-20"`

  - `"dev-full-thinking-2025-05-14"`

  - `"interleaved-thinking-2025-05-14"`

  - `"code-execution-2025-05-22"`

  - `"context-1m-2025-08-07"`

  - `"context-management-2025-06-27"`

  - `"model-context-window-exceeded-2025-08-26"`

  - `"fast-mode-2026-02-01"`

  - `"output-300k-2026-03-24"`

  - `"user-profiles-2026-03-24"`

  - `"user-profiles-2026-08-18"`

  - `"user-profiles-2026-09-04"`

  - `"advisor-tool-2026-03-01"`

  - `"managed-agents-2026-04-01"`

  - `"dreaming-2026-04-21"`

  - `"thinking-token-count-2026-05-13"`

  - `"server-side-fallback-2026-06-01"`

  - `"server-side-fallback-2026-07-01"`

  - `"fallback-credit-2026-06-01"`

  - `"fallback-credit-2026-07-01"`

  - `"agent-memory-2026-07-22"`

  - `"mid-conversation-tool-changes-2026-07-01"`

  - `"compact-2026-01-12"`

  - `"computer-use-2025-11-24"`

  - `"mcp-tunnels-2026-06-22"`

  - `"structured-outputs-2025-11-13"`

  - `"task-budgets-2026-03-13"`

  - `"thinking-display-updates-2026-08-18"`

  - `"mid-conversation-output-config-2026-07-01"`

  - `"thinking-binding-controls-2026-08-01"`

  - `"mid-conversation-system-clear-at-2026-08-21"`

  - `"compact-2026-09-04"`

  - `"inline-tools-2026-09-15"`

  - `"mcp-client-2026-09-15"`

  - `"ce-plugins-2026-09-01"`

  - `"spend-limit-reads-2026-09-26"`

  - `"telemetry-destinations-2026-08-11"`

  - `"webhooks-2026-10-07"`

  - `"admin-user-sign-out-2026-10-08"`

  - `"message-threads-2026-08-12"`

  - `"analytics-usage-cost-2026-08-24"`

  - `"experimental-claude-tag-2026-10-21"`

  - `"admin-ip-allowlist-2026-10-22"`

  - `"ce-claude-code-managed-settings-2026-10-06"`

  - `"ce-connectors-2026-09-16"`

  - `"ce-project-tags-2026-10-09"`

  - `"efs-2026-10-01"`

  - `"google-managed-data-controls-2026-09-01"`

  - `"mcp-client-2026-11-21"`

  - `"platform-efs-attestation-2026-11-05"`

  - `"resumption-2026-10-08"`

  - `"thinking-display-titles-2026-12-01"`

  - `"user-profiles-billing-2026-10-01"`

- `"anthropic-workspace-id": optional string`

  Optional header to select the Workspace for this request. The value is a Workspace ID (for example, `wrkspc_011CZkZaBF1tNoB5wlCeusgy`).

  Only needed for credentials that can act on more than one Workspace. A credential that belongs to a specific Workspace may omit it; if sent, it must match that Workspace.

## Returns

- `BetaTunnelCertificate object`

  A CA certificate attached to a tunnel.

  - `type: "tunnel_certificate"`

  - `id: string`

    Unique identifier for the certificate, prefixed with `tcrt_`.

  - `archived_at: string or null`

    RFC 3339 datetime string indicating when the certificate was archived. Null if it is still in the trusted set.

    format: date-time

  - `created_at: string`

    RFC 3339 datetime string indicating when the certificate was registered.

    format: date-time

  - `expires_at: string or null`

    RFC 3339 datetime string indicating when the certificate expires, or `null` if it does not expire.

    format: date-time

  - `fingerprint: string`

    Lowercase hex SHA-256 fingerprint of the certificate's DER encoding.

  - `tunnel_id: string`

    ID of the tunnel the certificate is registered against.

## Example

```bash
curl https://api.anthropic.com/v1/tunnels/$TUNNEL_ID/certificates/$CERTIFICATE_ID/archive \
    -X POST \
    -H 'Content-Length: 0' \
    -H 'anthropic-version: 2026-10-21' \
    -H 'anthropic-beta: mcp-tunnels-2026-06-22' \
    -H "Authorization: Bearer $ANTHROPIC_API_KEY"
```

### Response (200)

```json
{
  "id": "id",
  "archived_at": "2019-12-27T18:11:19.117Z",
  "created_at": "2019-12-27T18:11:19.117Z",
  "expires_at": "2019-12-27T18:11:19.117Z",
  "fingerprint": "fingerprint",
  "tunnel_id": "tunnel_id",
  "type": "tunnel_certificate"
}
```