---
title: Archive Tunnel Certificate
url: https://platform.claude.com/docs/en/api/beta/organization/mcp_tunnels/tunnel_certificates/archive
---

# Archive Tunnel Certificate

**POST** `/v1/organizations/tunnels/{tunnel_id}/certificates/{certificate_id}/archive`

**Deprecated**

**Deprecated.** This Admin API endpoint is superseded by `/v1/tunnels` on the Claude API and will be removed after a migration window. New integrations should use [`/v1/tunnels`](https://platform.claude.com/docs/en/api/beta/tunnels?sdk=http) with the `anthropic-beta: mcp-tunnels-2026-06-22` header and a WIF token carrying the `workspace:manage_tunnels` scope. Existing integrations continue to work with the `mcp-tunnels-2026-05-19` header and `org:manage_tunnels` scope during the migration window.

Archive a certificate, removing it from the set Anthropic trusts for this tunnel.

The certificate record is retained. Archiving the last non-archived
certificate is permitted; the tunnel rejects MCP traffic until a new
certificate is added.

## Path parameters

- `tunnel_id: string`

  ID of the Tunnel.

- `certificate_id: string`

  ID of the Tunnel Certificate.

## Headers

- `"anthropic-version": optional string`

  The version of the Claude API you want to use.

  Read more about versioning and our version history [here](https://platform.claude.com/docs/en/api/versioning?sdk=http).

- `"anthropic-beta": array of AnthropicBeta`

  This endpoint is in beta: requests must send `mcp-tunnels-2026-05-19` in this header.

  - `string`

  - `"computer-use-2024-10-22"`

  - `"computer-use-2025-01-24"`

  - `"output-128k-2025-02-19"`

  - `"mcp-client-2025-04-04"`

  - `"mcp-client-2025-11-20"`

  - `"dev-full-thinking-2025-05-14"`

  - `"interleaved-thinking-2025-05-14"`

  - `"code-execution-2025-05-22"`

  - `"context-1m-2025-08-07"`

  - `"context-management-2025-06-27"`

  - `"model-context-window-exceeded-2025-08-26"`

  - `"fast-mode-2026-02-01"`

  - `"output-300k-2026-03-24"`

  - `"user-profiles-2026-03-24"`

  - `"user-profiles-2026-08-18"`

  - `"user-profiles-2026-09-04"`

  - `"advisor-tool-2026-03-01"`

  - `"managed-agents-2026-04-01"`

  - `"dreaming-2026-04-21"`

  - `"thinking-token-count-2026-05-13"`

  - `"server-side-fallback-2026-06-01"`

  - `"server-side-fallback-2026-07-01"`

  - `"fallback-credit-2026-06-01"`

  - `"fallback-credit-2026-07-01"`

  - `"agent-memory-2026-07-22"`

  - `"mid-conversation-tool-changes-2026-07-01"`

  - `"compact-2026-01-12"`

  - `"computer-use-2025-11-24"`

  - `"mcp-tunnels-2026-06-22"`

  - `"structured-outputs-2025-11-13"`

  - `"task-budgets-2026-03-13"`

  - `"thinking-display-updates-2026-08-18"`

  - `"mid-conversation-output-config-2026-07-01"`

  - `"thinking-binding-controls-2026-08-01"`

  - `"mid-conversation-system-clear-at-2026-08-21"`

  - `"compact-2026-09-04"`

  - `"inline-tools-2026-09-15"`

  - `"mcp-client-2026-09-15"`

  - `"ce-plugins-2026-09-01"`

  - `"spend-limit-reads-2026-09-26"`

  - `"telemetry-destinations-2026-08-11"`

  - `"webhooks-2026-10-07"`

  - `"admin-user-sign-out-2026-10-08"`

  - `"message-threads-2026-08-12"`

  - `"analytics-usage-cost-2026-08-24"`

  - `"experimental-claude-tag-2026-10-21"`

  - `"admin-ip-allowlist-2026-10-22"`

  - `"ce-claude-code-managed-settings-2026-10-06"`

  - `"ce-connectors-2026-09-16"`

  - `"ce-project-tags-2026-10-09"`

  - `"efs-2026-10-01"`

  - `"google-managed-data-controls-2026-09-01"`

  - `"mcp-client-2026-11-21"`

  - `"platform-efs-attestation-2026-11-05"`

  - `"resumption-2026-10-08"`

  - `"thinking-display-titles-2026-12-01"`

  - `"user-profiles-billing-2026-10-01"`

## Returns

- `BetaOrganizationTunnelCertificate object`

  - `type: "tunnel_certificate"`

    Object type. Always `tunnel_certificate` for Tunnel Certificates.

    default: tunnel_certificate

  - `id: string`

    ID of the Tunnel Certificate.

  - `archived_at: string or null`

    RFC 3339 datetime string indicating when the certificate was archived, or
    `null` if it is not archived.

    format: date-time

  - `created_at: string`

    RFC 3339 datetime string indicating when the certificate was registered.

    format: date-time

  - `expires_at: string or null`

    RFC 3339 datetime string indicating when the certificate expires, or
    `null` if it does not expire.

    format: date-time

  - `fingerprint: string`

    The certificate's SHA-256 fingerprint, as a lowercase hex string.

  - `tunnel_id: string`

    ID of the Tunnel this certificate is registered against.

## Errors

Any method can also return the general [HTTP errors](https://platform.claude.com/docs/en/api/errors?sdk=http).

Each code below is the value of `error.details.error_code` in the response body.

- `sandbox_egress_restricted` (HTTP status 403)

  The request came from a Claude sandbox with restricted network access, which is not allowed to make this request. Send it from outside the sandbox, or from a sandbox with unrestricted network access.

## Example

```bash
curl https://api.anthropic.com/v1/organizations/tunnels/$TUNNEL_ID/certificates/$CERTIFICATE_ID/archive \
    -X POST \
    -H 'Content-Length: 0' \
    -H 'anthropic-version: 2026-10-21' \
    -H 'anthropic-beta: mcp-tunnels-2026-05-19' \
    -H "Authorization: Bearer $ANTHROPIC_API_KEY"
```

### Response (200)

```json
{
  "id": "tcrt_01JmWq4ZxnBvR7tKpY2sLdH9",
  "archived_at": "2024-11-01T23:59:27.427722Z",
  "created_at": "2024-10-30T23:58:27.427722Z",
  "expires_at": "2024-10-30T23:58:27.427722Z",
  "fingerprint": "9f86d081884c7d659a2feaa0c55ad015a3bf4f1b2b0b822cd15d6c15b0f00a08",
  "tunnel_id": "tnl_01Hx9Kp2RtQvMn3sWbYdLcF8",
  "type": "tunnel_certificate"
}
```