---
title: Archive Workspace
url: https://platform.claude.com/docs/en/api/beta/organization/workspaces/archive
---

# Archive Workspace

**POST** `/v1/organizations/workspaces/{workspace_id}/archive`

Archive Workspace

## Path parameters

- `workspace_id: string`

## Headers

- `"anthropic-version": optional string`

  The version of the Claude API you want to use.

  Read more about versioning and our version history [here](https://platform.claude.com/docs/en/api/versioning?sdk=http).

- `"anthropic-beta": optional array of AnthropicBeta`

  Optional. Send `efs-2026-10-01` in this header to use this endpoint's beta features: additional parameters, accepted values and response fields.

  - `string`

  - `"computer-use-2024-10-22"`

  - `"computer-use-2025-01-24"`

  - `"output-128k-2025-02-19"`

  - `"mcp-client-2025-04-04"`

  - `"mcp-client-2025-11-20"`

  - `"dev-full-thinking-2025-05-14"`

  - `"interleaved-thinking-2025-05-14"`

  - `"code-execution-2025-05-22"`

  - `"context-1m-2025-08-07"`

  - `"context-management-2025-06-27"`

  - `"model-context-window-exceeded-2025-08-26"`

  - `"fast-mode-2026-02-01"`

  - `"output-300k-2026-03-24"`

  - `"user-profiles-2026-03-24"`

  - `"user-profiles-2026-08-18"`

  - `"user-profiles-2026-09-04"`

  - `"advisor-tool-2026-03-01"`

  - `"managed-agents-2026-04-01"`

  - `"dreaming-2026-04-21"`

  - `"thinking-token-count-2026-05-13"`

  - `"server-side-fallback-2026-06-01"`

  - `"server-side-fallback-2026-07-01"`

  - `"fallback-credit-2026-06-01"`

  - `"fallback-credit-2026-07-01"`

  - `"agent-memory-2026-07-22"`

  - `"mid-conversation-tool-changes-2026-07-01"`

  - `"compact-2026-01-12"`

  - `"computer-use-2025-11-24"`

  - `"mcp-tunnels-2026-06-22"`

  - `"structured-outputs-2025-11-13"`

  - `"task-budgets-2026-03-13"`

  - `"thinking-display-updates-2026-08-18"`

  - `"mid-conversation-output-config-2026-07-01"`

  - `"thinking-binding-controls-2026-08-01"`

  - `"mid-conversation-system-clear-at-2026-08-21"`

  - `"compact-2026-09-04"`

  - `"inline-tools-2026-09-15"`

  - `"mcp-client-2026-09-15"`

  - `"ce-plugins-2026-09-01"`

  - `"spend-limit-reads-2026-09-26"`

  - `"telemetry-destinations-2026-08-11"`

  - `"webhooks-2026-10-07"`

  - `"admin-user-sign-out-2026-10-08"`

  - `"message-threads-2026-08-12"`

  - `"analytics-usage-cost-2026-08-24"`

  - `"experimental-claude-tag-2026-10-21"`

  - `"admin-ip-allowlist-2026-10-22"`

  - `"ce-claude-code-managed-settings-2026-10-06"`

  - `"ce-connectors-2026-09-16"`

  - `"ce-project-tags-2026-10-09"`

  - `"efs-2026-10-01"`

  - `"google-managed-data-controls-2026-09-01"`

  - `"mcp-client-2026-11-21"`

  - `"platform-efs-attestation-2026-11-05"`

  - `"resumption-2026-10-08"`

  - `"thinking-display-titles-2026-12-01"`

  - `"user-profiles-billing-2026-10-01"`

## Returns

- `BetaWorkspace object`

  - `type: "workspace"`

    Object type.

    For Workspaces, this is always `"workspace"`.

    default: workspace

  - `id: string`

    ID of the Workspace.

  - `archived_at: string or null`

    RFC 3339 datetime string indicating when the Workspace was archived, or `null` if the Workspace is not archived.

    format: date-time

  - `compartment_id: string`

    Identifier for this Workspace's encryption compartment. When you configure an
    AWS KMS customer-managed encryption key (CMEK) that isn't bound to a user
    profile, reference this value in your KMS key-policy condition so the key is
    scoped to this compartment. On GCP and Azure, Anthropic enforces the compartment
    binding automatically; you do not need to reference this value in your key
    configuration. See the CMEK integration guide for the required key
    configuration; unless your organization is on Claude Platform on AWS, it
    includes a separate value used during key validation. On Claude Platform on AWS
    there is no separate validation value: your organization's own key is validated
    against this Workspace's own value when it is attached, so if its key policy
    uses the compartment condition, add this value to it before attaching the key.

  - `created_at: string`

    RFC 3339 datetime string indicating when the Workspace was created.

    format: date-time

  - `data_residency: BetaDataResidency`

    Data residency configuration.

    - `allowed_inference_geos: array of BetaAllowedInferenceGeo or "unrestricted"`

      Permitted inference geo values. 'unrestricted' means all geos are allowed.

      - `Geos = array of BetaAllowedInferenceGeo`

        - `"global"`

        - `"us"`

      - `"unrestricted"`

    - `default_inference_geo: "global" or "us"`

      Default inference geo applied when requests omit the parameter.

      - `"global"`

      - `"us"`

    - `workspace_geo: "us"`

      Geographic region for workspace data storage. Immutable after creation.

  - `display_color: string`

    Hex color code representing the Workspace in the Anthropic Console.

  - `external_key_id: string or null`

    ID of the customer-managed encryption key (CMEK) configuration to use for this
    Workspace. Setting this field requires CMEK to be enabled for your
    organization. When set, data stored for this Workspace is encrypted with the
    referenced key. Create key configurations with the External Keys API. On
    Claude Platform on AWS the value for an AWS KMS key is the key's ARN, and your
    organization's own key must be a single-Region key in the same Region as the
    Workspace. If that key is outside the Workspace's AWS account, it can be attached
    only by updating an active Workspace. On that platform the key is validated
    against this Workspace when it is attached, so a key-policy problem is reported
    as an error on this request. This field is write-once: once a key is attached to
    a Workspace it cannot be detached or replaced. To rotate key material, rotate
    the underlying key on your cloud KMS; the `external_key_id` stays the same.

  - `name: string`

    Name of the Workspace.

  - `tags: map[string]`

    User-defined tags as string key-value pairs. Keys may not begin with `anthropic`.

  - `user_profile_id: string or null`

    ID of the user profile attached to the Workspace, or null if it has none. Every inference request through a Workspace that has a user profile must name that profile.

  - `inference_data_privacy: optional BetaInferenceDataPrivacy`

    Where the Workspace's retained inference data and transcript copies go, and whether Anthropic's human review applies. The API returns this object only if you send `efs-2026-10-01` in the `anthropic-beta` header. The object includes `safeguards_storage` even if your organization doesn't have External Storage enabled. Each of the object's other fields appears only if the corresponding feature is enabled.

    - `human_review: optional BetaAnthropicHumanReview`

      The Workspace's human review setting. Human review is off only while this is `disabled` and Anthropic's approval stands.

      - `type: "disabled" or "enabled"`

        - `"disabled"`

        - `"enabled"`

    - `safeguards_storage: optional BetaStorageMember`

      Where the data Anthropic's safeguards systems retain for the Workspace goes. `external` sends it to the External Storage that `external_storage_id` names. `internal` means no External Storage: it goes to Anthropic's storage or, on a cloud provider's platform, to that provider's storage. `none` means that the organization's zero data retention applies, even if External Storage is still attached. A recent change may not have taken effect yet.

      - `BetaInternalStorage object`

        No External Storage for this purpose.

        - `type: "internal"`

          default: internal

      - `BetaExternalStorageMember object`

        The organization's External Storage that `external_storage_id` names.

        - `type: "external"`

          default: external

        - `external_storage_id: string`

          The External Storage ID, which starts with `estrg_`. Through Claude Platform on AWS, storage whose `provider_config.type` is `aws` has its bucket ARN as its ID instead: `arn:<partition>:s3:::<bucket_name>`, where `<partition>` is the partition of the bucket's region.

      - `BetaNoStorage object`

        The organization's zero data retention applies. For `safeguards_storage` only.

        - `type: "none"`

          default: none

    - `transcripts_storage: optional BetaStorageMember`

      Where copies of the Workspace's transcripts and its cases (Anthropic's safety findings about those transcripts) go. `external` sends them to the External Storage that `external_storage_id` names. `internal` means no External Storage, so no copies are made. A recent change may not have taken effect yet.

## Errors

Any method can also return the general [HTTP errors](https://platform.claude.com/docs/en/api/errors?sdk=http).

Each code below is the value of `error.details.error_code` in the response body.

- `sandbox_egress_restricted` (HTTP status 403)

  The request came from a Claude sandbox with restricted network access, which is not allowed to make this request. Send it from outside the sandbox, or from a sandbox with unrestricted network access.

- `storage_attached_during_archive` (HTTP status 409)

  The Workspace was archived, but External Storage was attached to it during the archive and is still attached. To detach it, archive the Workspace again as a caller with the `data-controls:external-storage:attach` permission.

## Example

```bash
curl https://api.anthropic.com/v1/organizations/workspaces/$WORKSPACE_ID/archive \
    -X POST \
    -H 'Content-Length: 0' \
    -H 'anthropic-version: 2026-10-21' \
    -H "Authorization: Bearer $ANTHROPIC_API_KEY"
```

### Response (200)

```json
{
  "id": "wrkspc_01AbCdEfGhJkLmNpQrStUvWx",
  "archived_at": "2024-11-01T23:59:27.427722Z",
  "compartment_id": "f8a7b6c5-4d3e-4f1a-8b9c-0d1e2f3a4b5c",
  "created_at": "2024-10-30T23:58:27.427722Z",
  "data_residency": {
    "allowed_inference_geos": "unrestricted",
    "default_inference_geo": "global",
    "workspace_geo": "us"
  },
  "display_color": "#6C5BB9",
  "external_key_id": "ekey_01SDCCSbTxrXDpWc1phhtcfK",
  "name": "Workspace Name",
  "tags": {
    "env": "prod",
    "team": "platform"
  },
  "type": "workspace",
  "user_profile_id": "uprof_01SDCCSbTxrXDpWc1phhtcfK",
  "inference_data_privacy": {
    "human_review": {
      "type": "disabled"
    },
    "safeguards_storage": {
      "type": "internal"
    },
    "transcripts_storage": {
      "type": "internal"
    }
  }
}
```

## Example (Claude Platform on AWS)

```bash
curl https://aws-external-anthropic.$AWS_REGION.api.aws/v1/organizations/workspaces/$WORKSPACE_ID/archive \
    -X POST \
    -H 'anthropic-version: 2026-10-21' \
    --aws-sigv4 "aws:amz:$AWS_REGION:aws-external-anthropic" \
    --user "$AWS_ACCESS_KEY_ID:$AWS_SECRET_ACCESS_KEY" \
    -H "x-amz-security-token: $AWS_SESSION_TOKEN" \
    -H "anthropic-workspace-id: $ANTHROPIC_AWS_WORKSPACE_ID"
```

## Example (Google Cloud, Anthropic managed)

```bash
curl https://claude.googleapis.com/v1/projects/$ANTHROPIC_GOOGLE_CLOUD_PROJECT/locations/global/claudeOrganization/invoke/v1/organizations/workspaces/$WORKSPACE_ID/archive \
    -X POST \
    -H 'Content-Length: 0' \
    -H 'anthropic-version: 2026-10-21' \
    -H "Authorization: Bearer $(gcloud auth application-default print-access-token)"
```