---
title: Artifacts
url: https://platform.claude.com/docs/en/api/beta/organization/analytics/artifacts
---

# Artifacts

## Get Artifact Activity

**GET** `/v1/organizations/analytics/artifacts`

Get artifact-creation activity for a given day, broken out by MIME type.

Returns the full (`artifact_type`, `is_shared`) cube for the organization;
`next_page` is null except for grouped queries, which paginate. The cube
can be broken out per product, per member, or per RBAC group via
`group_by[]`, and scoped via `filter[]`. Requires an API key with the
`read:analytics` scope.

### Query parameters

- `date: string`

  UTC date in YYYY-MM-DD format. The day to get artifact activity for. Data is typically available with a 1-day lag (varies by query; the error for a too-recent date names the latest available day) and may be revised by a few percent over the following days. No earlier than 2026-01-01.

  format: date

- `"filter[]": optional array of string`

  Filters as `dimension:value`, e.g. `filter[]=rbac_group_id:{id}`. Repeat the param for OR within a dimension and across dimensions for AND. Supported dimensions on this endpoint: `artifact_type`, `is_shared`, `product`, `rbac_group_id`, `user_id`. Value forms: `artifact_type` is a canonical artifact MIME type (e.g. `text/markdown`) or `other`; `is_shared` is `true` or `false`; `product` is `chat_cowork_unified`, `chat`, `claude_code`, or `cowork` (the surfaces that create artifacts); `rbac_group_id` takes the tagged id (`rbac_group_...`, as emitted in responses and by the spend-limits API) or a bare group UUID, and matches users who held the group at any point during each covered UTC day (time-of-usage attribution); `user_id` takes a tagged user id (`user_...`), as emitted in responses. An unsupported dimension returns 400. At most 100 entries. `chat_cowork_unified` is accepted as a `product` value only where Chat and Cowork unified is available.

  maxItems: 100

- `"group_by[]": optional array of BetaAnalyticsArtifactGroupBy`

  Dimensions to break results out by: `product`, `user_id` and/or `rbac_group_id`. The ungrouped artifact-type cube is finite and returned in full; grouped queries multiply the cube and paginate via `next_page`. `product` takes the values `chat_cowork_unified`, `chat`, `claude_code`, or `cowork` (the surfaces that create artifacts). `rbac_group_id` attributes a user to every group they held at any point during the requested UTC day, so grouped rows are not an exclusive partition. At most 100 entries.

  maxItems: 100

  - `"product"`

  - `"rbac_group_id"`

  - `"user_id"`

- `limit: optional number`

  Maximum rows to return (1-1000, default 100). The ungrouped artifact-type cube is finite and returned in full; `limit` is the page size only when `group_by[]` multiplies the cube.

  minimum: 1, maximum: 1000

- `page: optional string`

  Opaque cursor from a previous response's `next_page` field. Only valid with `group_by[]` — the ungrouped cube is never paginated.

### Headers

- `"anthropic-version": optional string`

  The version of the Claude API you want to use.

  Read more about versioning and our version history [here](https://platform.claude.com/docs/en/api/versioning?sdk=http).

### Returns

- `data: array of BetaAnalyticsArtifactActivity`

  - `artifact_type: string`

    Canonical artifact MIME type (e.g. `text/markdown`, `application/vnd.ant.react`, `image/svg+xml`), or `other`. Claude Code and Cowork artifacts report as `text/html`.

  - `artifacts_created_count: number`

    Number of artifacts created in this bucket on the requested day

  - `distinct_user_count: number`

    Number of distinct users who created artifacts in this bucket on the requested day

  - `is_shared: boolean`

    Whether the artifacts in this bucket have ever been shared (a Claude Code / Cowork artifact is shared once anyone beyond its creator may open it: named members, the whole organization, or anyone with the link).

  - `published_artifacts_created_count: number`

    Number of those artifacts that have been published (for Claude Code / Cowork artifacts: open to anyone with the link); never exceeds `artifacts_created_count`

  - `product: optional string or null`

    Product that produced this row's activity: one of `chat`, `claude_code`, `cowork`, `office_agent`, or `chat_cowork_unified` (Chat and Cowork unified). These are the canonical Cost & Usage product names; an `office_agent` row's per-surface breakdown is in its `office_metrics`. On `/plugins` only `cowork`, `claude_code` and `chat_cowork_unified` occur (the only surfaces with plugin attribution); on `/artifacts` only `chat`, `claude_code`, `cowork` and `chat_cowork_unified` occur (the surfaces that create artifacts); `/apps/chat/projects` does not support the product dimension (a `product` entry in `group_by[]` or `filter[]` there is rejected). Present only when the request grouped by `product`.

  - `rbac_group_id: optional string or null`

    Tagged RBAC group identifier (`rbac_group_...`), matching the spend-limits API spelling. Present only when the request grouped by `rbac_group_id`.

  - `rbac_group_name: optional string or null`

    Resolved RBAC group display name, alongside `rbac_group_id` when name resolution is available. Null if the group has been deleted or its name could not be resolved; `rbac_group_id` remains the stable key.

  - `user_id: optional string or null`

    Tagged user identifier (e.g. `user_...`). Present only when the request grouped by `user_id`.

- `next_page: string or null`

  Cursor for the next page of a grouped query; always null for the ungrouped artifact-type cube, which is returned in full.

### Example

```bash
curl -G https://api.anthropic.com/v1/organizations/analytics/artifacts \
    -H 'anthropic-version: 2026-10-21' \
    -H "Authorization: Bearer $ANTHROPIC_API_KEY" \
    -d 'date=2026-09-01'
```

#### Response (200)

```json
{
  "data": [
    {
      "artifact_type": "artifact_type",
      "artifacts_created_count": 0,
      "distinct_user_count": 0,
      "is_shared": true,
      "published_artifacts_created_count": 0,
      "product": "product",
      "rbac_group_id": "rbac_group_id",
      "rbac_group_name": "rbac_group_name",
      "user_id": "user_id"
    }
  ],
  "next_page": "next_page"
}
```