---
title: Attach Bundle
url: https://platform.claude.com/docs/en/api/beta/organization/claude_tag/bundles/targets/create
---

# Attach Bundle

**POST** `/v1/organizations/claude_tag/bundles/{bundle_id}/targets`

Attach a Bundle to a Slack channel or a Slack workspace. A Bundle attached to a workspace can be used in the workspace and in every channel in it. Attaching a Bundle to a channel or workspace it is already attached to returns the existing Bundle Target. The channel or workspace must be set up: attaching never sets a channel up. A group direct message takes no Bundle and returns 400.

## Path parameters

- `bundle_id: string`

  The Bundle's identifier, starting with `capp_`.

## Headers

- `"anthropic-version": optional string`

  The version of the Claude API you want to use.

  Read more about versioning and our version history [here](https://platform.claude.com/docs/en/api/versioning?sdk=http).

- `"anthropic-beta": optional array of AnthropicBeta`

  This endpoint is in beta: requests must send `experimental-claude-tag-2026-10-21` in this header.

  - `string`

  - `"computer-use-2024-10-22"`

  - `"computer-use-2025-01-24"`

  - `"output-128k-2025-02-19"`

  - `"mcp-client-2025-04-04"`

  - `"mcp-client-2025-11-20"`

  - `"dev-full-thinking-2025-05-14"`

  - `"interleaved-thinking-2025-05-14"`

  - `"code-execution-2025-05-22"`

  - `"context-1m-2025-08-07"`

  - `"context-management-2025-06-27"`

  - `"model-context-window-exceeded-2025-08-26"`

  - `"fast-mode-2026-02-01"`

  - `"output-300k-2026-03-24"`

  - `"user-profiles-2026-03-24"`

  - `"user-profiles-2026-08-18"`

  - `"user-profiles-2026-09-04"`

  - `"advisor-tool-2026-03-01"`

  - `"managed-agents-2026-04-01"`

  - `"dreaming-2026-04-21"`

  - `"thinking-token-count-2026-05-13"`

  - `"server-side-fallback-2026-06-01"`

  - `"server-side-fallback-2026-07-01"`

  - `"fallback-credit-2026-06-01"`

  - `"fallback-credit-2026-07-01"`

  - `"agent-memory-2026-07-22"`

  - `"mid-conversation-tool-changes-2026-07-01"`

  - `"compact-2026-01-12"`

  - `"computer-use-2025-11-24"`

  - `"mcp-tunnels-2026-06-22"`

  - `"structured-outputs-2025-11-13"`

  - `"task-budgets-2026-03-13"`

  - `"thinking-display-updates-2026-08-18"`

  - `"mid-conversation-output-config-2026-07-01"`

  - `"thinking-binding-controls-2026-08-01"`

  - `"mid-conversation-system-clear-at-2026-08-21"`

  - `"compact-2026-09-04"`

  - `"inline-tools-2026-09-15"`

  - `"mcp-client-2026-09-15"`

  - `"ce-plugins-2026-09-01"`

  - `"spend-limit-reads-2026-09-26"`

  - `"telemetry-destinations-2026-08-11"`

  - `"webhooks-2026-10-07"`

  - `"admin-user-sign-out-2026-10-08"`

  - `"message-threads-2026-08-12"`

  - `"analytics-usage-cost-2026-08-24"`

  - `"experimental-claude-tag-2026-10-21"`

  - `"admin-ip-allowlist-2026-10-22"`

  - `"ce-claude-code-managed-settings-2026-10-06"`

  - `"ce-connectors-2026-09-16"`

  - `"ce-project-tags-2026-10-09"`

  - `"efs-2026-10-01"`

  - `"google-managed-data-controls-2026-09-01"`

  - `"mcp-client-2026-11-21"`

  - `"platform-efs-attestation-2026-11-05"`

  - `"resumption-2026-10-08"`

  - `"thinking-display-titles-2026-12-01"`

  - `"user-profiles-billing-2026-10-01"`

## Body parameters

- `target: BetaClaudeTagBundleTargetCreate`

  - `BetaClaudeTagSlackChannelBundleTargetCreate object`

    Attach the Bundle to a Slack channel.

    - `type: "slack_channel"`

    - `slack_channel_id: string`

      The identifier of the Slack channel to attach the Bundle to, starting with `slch_`. It is the channel object's `id`, not Slack's `channel_id`.

      minLength: 8, maxLength: 64

  - `BetaClaudeTagSlackWorkspaceBundleTargetCreate object`

    Attach the Bundle to a Slack workspace.

    - `type: "slack_workspace"`

    - `slack_workspace_id: string`

      The identifier of the Slack workspace to attach the Bundle to, starting with `slws_`.

      minLength: 8, maxLength: 64

## Returns

- `BetaClaudeTagBundleTarget = BetaClaudeTagSlackChannelBundleTarget or BetaClaudeTagSlackWorkspaceBundleTarget`

  One Bundle attached to one Slack channel or one Slack workspace. More types of target can be added.

  - `BetaClaudeTagSlackChannelBundleTarget object`

    One Bundle attached to one Slack channel. The Bundle can be used in that channel only.

    - `type: "slack_channel"`

    - `id: string`

      The Bundle Target's identifier. Starts with `btgt_`. No two Bundle Targets have the same one, and the same Bundle and target always give the same one, also after a detach and a new attach. It is opaque.

    - `created_at: string`

      Time the Bundle was attached.

      format: date-time

    - `slack_channel_id: string`

      The identifier of the Slack channel the Bundle is attached to, starting with `slch_`. It is the channel object's `id`, not Slack's `channel_id`.

  - `BetaClaudeTagSlackWorkspaceBundleTarget object`

    One Bundle attached to one Slack workspace. The Bundle can be used in the workspace and in every channel in it.

    - `type: "slack_workspace"`

    - `id: string`

      The Bundle Target's identifier. Starts with `btgt_`. No two Bundle Targets have the same one, and the same Bundle and target always give the same one, also after a detach and a new attach. It is opaque.

    - `created_at: string`

      Time the Bundle was attached.

      format: date-time

    - `slack_workspace_id: string`

      The identifier of the Slack workspace the Bundle is attached to, starting with `slws_`.

## Errors

Any method can also return the general [HTTP errors](https://platform.claude.com/docs/en/api/errors?sdk=http).

Each code below is the value of `error.details.error_code` in the response body.

- `api_key_scope_missing` (HTTP status 403)

  The API key lacks the scope the request needs: `read:claude_tag` for a read, `write:claude_tag` for a change.

- `claude_tag_writes_not_enabled` (HTTP status 403)

  Changes through the Claude Tag API are not enabled for the organization.

- `compliance_configuration_restricted` (HTTP status 403)

  The organization's compliance configuration does not let Claude Tag store anything new.

- `organization_level_scoped_api_key_required` (HTTP status 403)

  The credential is not a scoped API key that is bound at the organization level.

## Example

```bash
curl https://api.anthropic.com/v1/organizations/claude_tag/bundles/$BUNDLE_ID/targets \
    -H 'Content-Type: application/json' \
    -H 'anthropic-version: 2026-10-21' \
    -H 'anthropic-beta: experimental-claude-tag-2026-10-21' \
    -H "Authorization: Bearer $ANTHROPIC_API_KEY" \
    -d '{
          "slack_channel_id": "slch_01SvpyRQK3nN6eH9uhRA7n1q",
          "type": "slack_channel"
        }'
```

### Response (200)

```json
{
  "id": "id",
  "created_at": "2019-12-27T18:11:19.117Z",
  "slack_channel_id": "slack_channel_id",
  "type": "slack_channel"
}
```