---
title: Batches
url: https://platform.claude.com/docs/en/api/beta/messages/batches
---

# Batches

## Create a Message Batch

**POST** `/v1/messages/batches`

Send a batch of Message creation requests.

The Message Batches API can be used to process multiple Messages API requests at once. Once a Message Batch is created, it begins processing immediately. Batches can take up to 24 hours to complete.

Learn more about the Message Batches API in our [user guide](https://platform.claude.com/docs/en/build-with-claude/batch-processing?sdk=http)

### Headers

- `"anthropic-version": optional string`

  The version of the Claude API you want to use.

  Read more about versioning and our version history [here](https://platform.claude.com/docs/en/api/versioning?sdk=http).

- `"anthropic-beta": optional array of AnthropicBeta`

  Optional header to specify the beta version(s) you want to use.

  - `string`

  - `"computer-use-2024-10-22"`

  - `"computer-use-2025-01-24"`

  - `"output-128k-2025-02-19"`

  - `"mcp-client-2025-04-04"`

  - `"mcp-client-2025-11-20"`

  - `"dev-full-thinking-2025-05-14"`

  - `"interleaved-thinking-2025-05-14"`

  - `"code-execution-2025-05-22"`

  - `"context-1m-2025-08-07"`

  - `"context-management-2025-06-27"`

  - `"model-context-window-exceeded-2025-08-26"`

  - `"fast-mode-2026-02-01"`

  - `"output-300k-2026-03-24"`

  - `"user-profiles-2026-03-24"`

  - `"user-profiles-2026-08-18"`

  - `"user-profiles-2026-09-04"`

  - `"advisor-tool-2026-03-01"`

  - `"managed-agents-2026-04-01"`

  - `"dreaming-2026-04-21"`

  - `"thinking-token-count-2026-05-13"`

  - `"server-side-fallback-2026-06-01"`

  - `"server-side-fallback-2026-07-01"`

  - `"fallback-credit-2026-06-01"`

  - `"fallback-credit-2026-07-01"`

  - `"agent-memory-2026-07-22"`

  - `"mid-conversation-tool-changes-2026-07-01"`

  - `"compact-2026-01-12"`

  - `"computer-use-2025-11-24"`

  - `"mcp-tunnels-2026-06-22"`

  - `"structured-outputs-2025-11-13"`

  - `"task-budgets-2026-03-13"`

  - `"thinking-display-updates-2026-08-18"`

  - `"mid-conversation-output-config-2026-07-01"`

  - `"thinking-binding-controls-2026-08-01"`

  - `"mid-conversation-system-clear-at-2026-08-21"`

  - `"compact-2026-09-04"`

  - `"inline-tools-2026-09-15"`

  - `"mcp-client-2026-09-15"`

  - `"ce-plugins-2026-09-01"`

  - `"spend-limit-reads-2026-09-26"`

  - `"telemetry-destinations-2026-08-11"`

  - `"webhooks-2026-10-07"`

  - `"admin-user-sign-out-2026-10-08"`

  - `"message-threads-2026-08-12"`

  - `"analytics-usage-cost-2026-08-24"`

  - `"experimental-claude-tag-2026-10-21"`

  - `"admin-ip-allowlist-2026-10-22"`

  - `"ce-claude-code-managed-settings-2026-10-06"`

  - `"ce-connectors-2026-09-16"`

  - `"ce-project-tags-2026-10-09"`

  - `"efs-2026-10-01"`

  - `"google-managed-data-controls-2026-09-01"`

  - `"mcp-client-2026-11-21"`

  - `"platform-efs-attestation-2026-11-05"`

  - `"resumption-2026-10-08"`

  - `"thinking-display-titles-2026-12-01"`

  - `"user-profiles-billing-2026-10-01"`

- `"anthropic-user-profile-id": optional string`

  The user profile ID to attribute the requests in this batch to. Use when acting on behalf of a party other than your organization. Applies to every request in the batch; an individual request whose `user_profile_id` body field conflicts with this header is errored.

- `"anthropic-workspace-id": optional string`

  Optional header to select the Workspace for this request. The value is a Workspace ID (for example, `wrkspc_011CZkZaBF1tNoB5wlCeusgy`).

  Only needed for credentials that can act on more than one Workspace. A credential that belongs to a specific Workspace may omit it; if sent, it must match that Workspace.

### Body parameters

- `requests: array of object`

  List of requests for prompt completion. Each is an individual request to create a Message.

  minItems: 1, maxItems: 100000

  - `custom_id: string`

    Developer-provided ID created for each request in a Message Batch. Useful for matching results to requests, as results may be given out of request order.

    Must be unique for each request within the Message Batch.

    minLength: 1, maxLength: 64, pattern: ^[a-zA-Z0-9_-]{1,64}$

  - `params: object`

    Messages API creation parameters for the individual request.

    See the [Messages API reference](https://platform.claude.com/docs/en/api/messages?sdk=http) for full documentation on available parameters.

    - `max_tokens: number`

      The maximum number of tokens to generate before stopping.

      Note that our models may stop _before_ reaching this maximum. The limit applies to each call to the requested model. A request that uses server tools can call the model more than once, so `usage.output_tokens` can exceed `max_tokens`.

      Set to `0` to populate the [prompt cache](https://platform.claude.com/docs/en/build-with-claude/prompt-caching?sdk=http#pre-warming-the-cache) without generating a response.

      Different models have different maximum values for this parameter.  See [models](https://platform.claude.com/docs/en/about-claude/models/overview?sdk=http) for details.

      minimum: 0

    - `messages: array of BetaMessageParam`

      Input messages.

      Our models are trained to operate on alternating `user` and `assistant` conversational turns. When creating a new `Message`, you specify the prior conversational turns with the `messages` parameter, and the model then generates the next `Message` in the conversation. Consecutive `user` or `assistant` turns in your request will be combined into a single turn.

      Each input message must be an object with a `role` and `content`. You can specify a single `user`-role message, or you can include multiple `user` and `assistant` messages.

      If the final message uses the `assistant` role, the response content will continue immediately from the content in that message. This can be used to constrain part of the model's response. This is called prefill. On models that don't support prefill, creating a message that ends with a partial `assistant` response returns a 400 error. See [Prefill not supported](https://platform.claude.com/docs/en/api/errors?sdk=http#prefill-not-supported).

      Example with a single `user` message:

      ```json
      [{"role": "user", "content": "Hello, Claude"}]
      ```

      Example with multiple conversational turns:

      ```json
      [
        {"role": "user", "content": "Hello there."},
        {"role": "assistant", "content": "Hi, I'm Claude. How can I help you?"},
        {"role": "user", "content": "Can you explain LLMs in plain English?"},
      ]
      ```

      Example with a partially-filled response from Claude, for models that support prefill:

      ```json
      [
        {"role": "user", "content": "What's the Greek name for Sun? (A) Sol (B) Helios (C) Sun"},
        {"role": "assistant", "content": "The best answer is ("},
      ]
      ```

      Each input message `content` may be either a single `string` or an array of content blocks, where each block has a specific `type`. Using a `string` for `content` is shorthand for an array of one content block of type `"text"`. The following input messages are equivalent:

      ```json
      {"role": "user", "content": "Hello, Claude"}
      ```

      ```json
      {"role": "user", "content": [{"type": "text", "text": "Hello, Claude"}]}
      ```

      See [input examples](https://platform.claude.com/docs/en/build-with-claude/working-with-messages?sdk=http).

      Note that if you want to include a [system prompt](https://platform.claude.com/docs/en/build-with-claude/prompt-engineering/claude-prompting-best-practices?sdk=http#give-claude-a-role), you can use the top-level `system` parameter.

      There is a limit of 100,000 messages in a single request.

      - `BetaUserMessageParam object`

        - `content: BetaMessageContentParam`

          - `string`

          - `array of BetaContentBlockParam`

            - `BetaTextBlockParam object`

              - `type: "text"`

              - `text: string`

                minLength: 1

              - `cache_control: optional BetaCacheControlEphemeral or null`

                Create a cache control breakpoint at this content block.

                - `type: "ephemeral"`

                - `ttl: optional "5m" or "1h"`

                  The time-to-live for the cache control breakpoint.

                  This may be one the following values:

                  - `5m`: 5 minutes
                  - `1h`: 1 hour

                  Defaults to `5m`. See [prompt caching pricing](https://platform.claude.com/docs/en/build-with-claude/prompt-caching?sdk=http) for details.

                  - `"5m"`

                  - `"1h"`

              - `citations: optional array of BetaTextCitationParam or null`

                - `BetaCitationCharLocationParam object`

                  - `type: "char_location"`

                  - `cited_text: string`

                  - `document_index: number`

                    minimum: 0

                  - `document_title: string or null`

                    minLength: 1, maxLength: 500

                  - `end_char_index: number`

                  - `start_char_index: number`

                    minimum: 0

                - `BetaCitationPageLocationParam object`

                  - `type: "page_location"`

                  - `cited_text: string`

                  - `document_index: number`

                    minimum: 0

                  - `document_title: string or null`

                    minLength: 1, maxLength: 500

                  - `end_page_number: number`

                  - `start_page_number: number`

                    minimum: 1

                - `BetaCitationContentBlockLocationParam object`

                  - `type: "content_block_location"`

                  - `cited_text: string`

                    The full text of the cited block range, concatenated.

                    Always equals the contents of `content[start_block_index:end_block_index]` joined together. The text block is the minimal citable unit; this field is never a substring of a single block. Not counted toward output tokens, and not counted toward input tokens when sent back in subsequent turns.

                  - `document_index: number`

                    minimum: 0

                  - `document_title: string or null`

                    minLength: 1, maxLength: 500

                  - `end_block_index: number`

                    Exclusive 0-based end index of the cited block range in the source's `content` array.

                    Always greater than `start_block_index`; a single-block citation has `end_block_index = start_block_index + 1`.

                  - `start_block_index: number`

                    0-based index of the first cited block in the source's `content` array.

                    minimum: 0

                - `BetaCitationWebSearchResultLocationParam object`

                  - `type: "web_search_result_location"`

                  - `cited_text: string`

                  - `encrypted_index: string`

                  - `title: string or null`

                    minLength: 1, maxLength: 512

                  - `url: string`

                    minLength: 1

                - `BetaCitationSearchResultLocationParam object`

                  - `type: "search_result_location"`

                  - `cited_text: string`

                    The full text of the cited block range, concatenated.

                    Always equals the contents of `content[start_block_index:end_block_index]` joined together. The text block is the minimal citable unit; this field is never a substring of a single block. Not counted toward output tokens, and not counted toward input tokens when sent back in subsequent turns.

                  - `end_block_index: number`

                    Exclusive 0-based end index of the cited block range in the source's `content` array.

                    Always greater than `start_block_index`; a single-block citation has `end_block_index = start_block_index + 1`.

                  - `search_result_index: number`

                    0-based index of the cited search result among all `search_result` content blocks in the request, in the order they appear across messages and tool results.

                    Counted separately from `document_index`; server-side web search results are not included in this count.

                    minimum: 0

                  - `source: string`

                  - `start_block_index: number`

                    0-based index of the first cited block in the source's `content` array.

                    minimum: 0

                  - `title: string or null`

            - `BetaImageBlockParam object`

              - `type: "image"`

              - `source: BetaBase64ImageSource or BetaURLImageSource or BetaFileImageSource`

                - `BetaBase64ImageSource object`

                  - `type: "base64"`

                  - `data: string`

                    format: byte

                  - `media_type: "image/jpeg" or "image/png" or "image/gif" or "image/webp"`

                    - `"image/jpeg"`

                    - `"image/png"`

                    - `"image/gif"`

                    - `"image/webp"`

                - `BetaURLImageSource object`

                  - `type: "url"`

                  - `url: string`

                - `BetaFileImageSource object`

                  - `type: "file"`

                  - `file_id: string`

              - `cache_control: optional BetaCacheControlEphemeral or null`

                Create a cache control breakpoint at this content block.

              - `transformations: optional BetaImageTransformationsParam or null`

                Configures the transformations the server applies to this image before the model observes it. Each key names a condition the server transforms images for; its value selects the transformation applied. Omitted keys keep their default behavior, and an empty object is equivalent to omitting the field.

                - `oversized_image: optional "downsize" or "error"`

                  What the server does when this image exceeds the model's maximum image size. `"downsize"` (the default) scales the image down to fit, which changes the dimensions the model observes without telling you. `"error"` instead rejects the request with a 400 error naming the image's dimensions and the largest dimensions that fit, so you can scale the image deliberately — your image is never silently scaled down.

                  - `"downsize"`

                  - `"error"`

            - `BetaRequestDocumentBlock object`

              - `type: "document"`

              - `source: BetaBase64PDFSource or BetaPlainTextSource or BetaContentBlockSource or 2 more`

                - `BetaBase64PDFSource object`

                  - `type: "base64"`

                  - `data: string`

                    format: byte

                  - `media_type: "application/pdf"`

                - `BetaPlainTextSource object`

                  - `type: "text"`

                  - `data: string`

                  - `media_type: "text/plain"`

                - `BetaContentBlockSource object`

                  - `type: "content"`

                  - `content: string or array of BetaContentBlockSourceContent`

                    - `string`

                    - `BetaContentBlockSourceContent = array of BetaContentBlockSourceContent`

                      - `BetaTextBlockParam object`

                      - `BetaImageBlockParam object`

                - `BetaURLPDFSource object`

                  - `type: "url"`

                  - `url: string`

                - `BetaFileDocumentSource object`

                  - `type: "file"`

                  - `file_id: string`

              - `cache_control: optional BetaCacheControlEphemeral or null`

                Create a cache control breakpoint at this content block.

              - `citations: optional BetaCitationsConfigParam or null`

                - `enabled: optional boolean`

              - `context: optional string or null`

                minLength: 1

              - `title: optional string or null`

                minLength: 1, maxLength: 500

            - `BetaSearchResultBlockParam object`

              - `type: "search_result"`

              - `content: array of BetaTextBlockParam`

                - `type: "text"`

                - `text: string`

                  minLength: 1

                - `cache_control: optional BetaCacheControlEphemeral or null`

                  Create a cache control breakpoint at this content block.

                - `citations: optional array of BetaTextCitationParam or null`

              - `source: string`

              - `title: string`

              - `cache_control: optional BetaCacheControlEphemeral or null`

                Create a cache control breakpoint at this content block.

              - `citations: optional BetaCitationsConfigParam`

            - `BetaThinkingBlockParam object`

              - `type: "thinking"`

              - `signature: string`

                The `signature` value of this thinking block, exactly as returned by the API in a previous response. Used to verify that the block was generated by Claude.

                Thinking blocks must be passed back unmodified and in their original order; a modified block results in a 400 `invalid_request_error`.

              - `thinking: string`

                The `thinking` text of this block as returned by the API.

            - `BetaRedactedThinkingBlockParam object`

              - `type: "redacted_thinking"`

              - `data: string`

                The `data` value of this redacted thinking block, exactly as returned by the API in a previous response. Opaque and encrypted; pass it back unchanged.

            - `BetaToolUseBlockParam object`

              - `type: "tool_use"`

              - `id: string`

                pattern: ^[a-zA-Z0-9_-]+$

              - `input: map[unknown]`

              - `name: string`

                minLength: 1, maxLength: 200

              - `cache_control: optional BetaCacheControlEphemeral or null`

                Create a cache control breakpoint at this content block.

              - `caller: optional BetaDirectCaller or BetaServerToolCaller or BetaServerToolCaller20260120`

                - `BetaDirectCaller object`

                  Tool invocation directly from the model.

                  - `type: "direct"`

                - `BetaServerToolCaller object`

                  Tool invocation generated by a server-side tool.

                  - `type: "code_execution_20250825"`

                  - `tool_id: string`

                    pattern: ^srvtoolu_[a-zA-Z0-9_]+$

                - `BetaServerToolCaller20260120 object`

                  - `type: "code_execution_20260120"`

                  - `tool_id: string`

                    pattern: ^srvtoolu_[a-zA-Z0-9_]+$

              - `toolset_name: optional string or null`

                For a toolset member tool_use, the toolset family this member belongs to.

                minLength: 1, maxLength: 64, pattern: ^[a-zA-Z0-9_-]+$

            - `BetaToolResultBlockParam object`

              - `type: "tool_result"`

              - `tool_use_id: string`

                pattern: ^[a-zA-Z0-9_-]+$

              - `cache_control: optional BetaCacheControlEphemeral or null`

                Create a cache control breakpoint at this content block.

              - `content: optional string or array of BetaTextBlockParam or BetaImageBlockParam or BetaSearchResultBlockParam or 3 more`

                - `string`

                - `array of BetaTextBlockParam or BetaImageBlockParam or BetaSearchResultBlockParam or 3 more`

                  - `BetaTextBlockParam object`

                  - `BetaImageBlockParam object`

                  - `BetaSearchResultBlockParam object`

                  - `BetaRequestDocumentBlock object`

                  - `BetaToolReferenceBlockParam object`

                    Tool reference block that can be included in tool_result content.

                    - `type: "tool_reference"`

                    - `tool_name: string`

                      minLength: 1, maxLength: 256, pattern: ^[a-zA-Z0-9_-]{1,256}$

                    - `cache_control: optional BetaCacheControlEphemeral or null`

                      Create a cache control breakpoint at this content block.

                  - `BetaBrowserStateBlockParam object`

                    The caller's browser state after a browser toolset member call —
                    the full inventory of open tabs, which tab is active, and any side
                    effects (tabs opened, download state changes) the call produced.

                    At most one per `tool_result`, only on a non-error result answering a
                    browser toolset member `tool_use`. The server renders the
                    model-visible text from it; the model never sees the raw fields.

                    - `type: "browser_state"`

                    - `tabs: array of BetaBrowserStateTabEntry`

                      All tabs open in the browser after this call — the full inventory, not a delta. May be empty. Whenever non-empty, exactly one entry carries `active: true`.

                      maxItems: 100

                      - `tab_id: string`

                        The caller-assigned identifier for this tab, unique within the inventory.

                        minLength: 1, maxLength: 4096, pattern: ^[^\x00-\x1f\x7f-\x9f\u2028\u2029]*$

                      - `title: string`

                        The title of the page the tab is showing. May be empty.

                        maxLength: 4096, pattern: ^[^\x00-\x1f\x7f-\x9f\u2028\u2029]*$

                      - `url: string`

                        The URL of the page the tab is showing. May be empty.

                        maxLength: 4096, pattern: ^[^\x00-\x1f\x7f-\x9f\u2028\u2029]*$

                      - `active: optional boolean`

                        Whether this tab is the active tab after this call. Whenever `tabs` is non-empty, exactly one entry is marked `active: true`.

                    - `cache_control: optional BetaCacheControlEphemeral or null`

                      Create a cache control breakpoint at this content block.

                    - `state_changes: optional array of BetaBrowserStateChange or null`

                      Tabs opened and download state changes during this call. "Nothing to report" is expressed by omitting the field, never by an empty list.

                      minItems: 1, maxItems: 200

                      - `BetaBrowserStateChangeTabOpened object`

                        A tab this call's execution opened that remains open at its end —
                        the creation delta of the `tabs` inventory, not an event log.

                        Carries only the `tab_id`; the tab's `title` and `url` live on its
                        `tabs` entry, which must include the same `tab_id`. A tab opened
                        during a failed call gets no deferred `tab_opened`; it simply appears
                        in the next result's `tabs` inventory.

                        - `type: "tab_opened"`

                        - `tab_id: string`

                          The `tab_id` of the opened tab, present in `tabs`.

                          minLength: 1, maxLength: 4096, pattern: ^[^\x00-\x1f\x7f-\x9f\u2028\u2029]*$

                      - `BetaBrowserStateChangeDownloadStarted object`

                        A file download that started during this call.

                        - `type: "download_started"`

                        - `download_id: string`

                          The caller-assigned identifier for this download, stable across the state changes reporting it.

                          minLength: 1, maxLength: 4096, pattern: ^[^\x00-\x1f\x7f-\x9f\u2028\u2029]*$

                        - `url: string`

                          The final post-redirect URL the download was served from.

                          maxLength: 4096, pattern: ^[^\x00-\x1f\x7f-\x9f\u2028\u2029]*$

                      - `BetaBrowserStateChangeDownloadCompleted object`

                        A file download that finished during this call, reported with the
                        same `download_id` as its `download_started` — or without a prior
                        `download_started`, when the download finished during the call that
                        started it (at most one state change per `download_id` per result).

                        - `type: "download_completed"`

                        - `download_id: string`

                          The caller-assigned identifier for this download, stable across the state changes reporting it.

                          minLength: 1, maxLength: 4096, pattern: ^[^\x00-\x1f\x7f-\x9f\u2028\u2029]*$

                        - `url: string`

                          The final post-redirect URL the download was served from.

                          maxLength: 4096, pattern: ^[^\x00-\x1f\x7f-\x9f\u2028\u2029]*$

                        - `path: optional string or null`

                          Where the executor saved the file, on the executor's filesystem. Only included when another tool in the same environment can read the file at that path.

                          maxLength: 4096, pattern: ^[^\x00-\x1f\x7f-\x9f\u2028\u2029]*$

                        - `size_bytes: optional number or null`

                          The completed download's size.

                          minimum: 0

                      - `BetaBrowserStateChangeDownloadFailed object`

                        A file download that failed — or was cancelled — during this call.

                        - `type: "download_failed"`

                        - `download_id: string`

                          The caller-assigned identifier for this download, stable across the state changes reporting it.

                          minLength: 1, maxLength: 4096, pattern: ^[^\x00-\x1f\x7f-\x9f\u2028\u2029]*$

                        - `url: string`

                          The final post-redirect URL the download was served from.

                          maxLength: 4096, pattern: ^[^\x00-\x1f\x7f-\x9f\u2028\u2029]*$

                        - `error: optional string or null`

                          The failure or cancellation detail, when known.

                          maxLength: 4096, pattern: ^[^\x00-\x1f\x7f-\x9f\u2028\u2029]*$

              - `is_error: optional boolean`

              - `status: optional "running" or "completed" or "failed"`

                The state of the tool call after this result. `running` keeps the call open, so that later `user` messages can send more results for it. `running` works only for a call to a custom tool that the request defines, and only when the model made that call directly, not from code execution. The request must then declare the `wait_20261101` tool. `completed` and `failed` end the call, and `failed` means the same as `is_error: true`. `status` and `is_error` cannot be sent together. Without `status`, the call ends as `failed` if `is_error` is true, and as `completed` otherwise.

                - `"running"`

                - `"completed"`

                - `"failed"`

              - `toolset_name: optional string or null`

                For a toolset member tool_result, the toolset family of the paired tool_use.

                minLength: 1, maxLength: 64, pattern: ^[a-zA-Z0-9_-]+$

            - `BetaServerToolUseBlockParam object`

              - `type: "server_tool_use"`

              - `id: string`

                pattern: ^srvtoolu_[a-zA-Z0-9_]+$

              - `input: map[unknown]`

              - `name: "advisor" or "web_search" or "web_fetch" or 5 more`

                - `"advisor"`

                - `"web_search"`

                - `"web_fetch"`

                - `"code_execution"`

                - `"bash_code_execution"`

                - `"text_editor_code_execution"`

                - `"tool_search_tool_regex"`

                - `"tool_search_tool_bm25"`

              - `cache_control: optional BetaCacheControlEphemeral or null`

                Create a cache control breakpoint at this content block.

              - `caller: optional BetaDirectCaller or BetaServerToolCaller or BetaServerToolCaller20260120`

                - `BetaDirectCaller object`

                  Tool invocation directly from the model.

                - `BetaServerToolCaller object`

                  Tool invocation generated by a server-side tool.

                - `BetaServerToolCaller20260120 object`

            - `BetaWebSearchToolResultBlockParam object`

              - `type: "web_search_tool_result"`

              - `content: BetaWebSearchToolResultBlockParamContent`

                - `ResultBlock = array of BetaWebSearchResultBlockParam`

                  - `type: "web_search_result"`

                  - `encrypted_content: string`

                  - `title: string`

                  - `url: string`

                  - `page_age: optional string or null`

                - `BetaWebSearchToolRequestErrorObject object`

                  - `type: "web_search_tool_result_error"`

                  - `error_code: BetaWebSearchToolResultErrorCode`

                    - `"invalid_tool_input"`

                    - `"unavailable"`

                    - `"max_uses_exceeded"`

                    - `"too_many_requests"`

                    - `"query_too_long"`

                    - `"request_too_large"`

              - `tool_use_id: string`

                pattern: ^srvtoolu_[a-zA-Z0-9_]+$

              - `cache_control: optional BetaCacheControlEphemeral or null`

                Create a cache control breakpoint at this content block.

              - `caller: optional BetaDirectCaller or BetaServerToolCaller or BetaServerToolCaller20260120`

                - `BetaDirectCaller object`

                  Tool invocation directly from the model.

                - `BetaServerToolCaller object`

                  Tool invocation generated by a server-side tool.

                - `BetaServerToolCaller20260120 object`

            - `BetaWebFetchToolResultBlockParam object`

              - `type: "web_fetch_tool_result"`

              - `content: BetaWebFetchToolResultErrorBlockParam or BetaWebFetchBlockParam`

                - `BetaWebFetchToolResultErrorBlockParam object`

                  - `type: "web_fetch_tool_result_error"`

                  - `error_code: BetaWebFetchToolResultErrorCode`

                    - `"invalid_tool_input"`

                    - `"url_too_long"`

                    - `"url_not_allowed"`

                    - `"url_not_in_prior_context"`

                    - `"url_not_accessible"`

                    - `"unsupported_content_type"`

                    - `"too_many_requests"`

                    - `"max_uses_exceeded"`

                    - `"unavailable"`

                    - `"content_too_large"`

                - `BetaWebFetchBlockParam object`

                  - `type: "web_fetch_result"`

                  - `content: BetaRequestDocumentBlock`

                  - `url: string`

                    Fetched content URL

                  - `retrieved_at: optional string or null`

                    ISO 8601 timestamp when the content was retrieved

              - `tool_use_id: string`

                pattern: ^srvtoolu_[a-zA-Z0-9_]+$

              - `cache_control: optional BetaCacheControlEphemeral or null`

                Create a cache control breakpoint at this content block.

              - `caller: optional BetaDirectCaller or BetaServerToolCaller or BetaServerToolCaller20260120`

                - `BetaDirectCaller object`

                  Tool invocation directly from the model.

                - `BetaServerToolCaller object`

                  Tool invocation generated by a server-side tool.

                - `BetaServerToolCaller20260120 object`

            - `BetaAdvisorToolResultBlockParam object`

              - `type: "advisor_tool_result"`

              - `content: BetaAdvisorToolResultErrorParam or BetaAdvisorResultBlockParam or BetaAdvisorRedactedResultBlockParam`

                - `BetaAdvisorToolResultErrorParam object`

                  - `type: "advisor_tool_result_error"`

                  - `error_code: "max_uses_exceeded" or "prompt_too_long" or "too_many_requests" or 4 more`

                    - `"max_uses_exceeded"`

                    - `"prompt_too_long"`

                    - `"too_many_requests"`

                    - `"overloaded"`

                    - `"unavailable"`

                    - `"execution_time_exceeded"`

                    - `"model_not_found"`

                - `BetaAdvisorResultBlockParam object`

                  - `type: "advisor_result"`

                  - `text: string`

                  - `stop_reason: optional string or null`

                - `BetaAdvisorRedactedResultBlockParam object`

                  - `type: "advisor_redacted_result"`

                  - `encrypted_content: string`

                    Opaque blob produced by a prior response; must be round-tripped verbatim.

                  - `stop_reason: optional string or null`

              - `tool_use_id: string`

                pattern: ^srvtoolu_[a-zA-Z0-9_]+$

              - `cache_control: optional BetaCacheControlEphemeral or null`

                Create a cache control breakpoint at this content block.

            - `BetaCodeExecutionToolResultBlockParam object`

              - `type: "code_execution_tool_result"`

              - `content: BetaCodeExecutionToolResultBlockParamContent`

                - `BetaCodeExecutionToolResultErrorParam object`

                  - `type: "code_execution_tool_result_error"`

                  - `error_code: BetaCodeExecutionToolResultErrorCode`

                    - `"invalid_tool_input"`

                    - `"unavailable"`

                    - `"too_many_requests"`

                    - `"execution_time_exceeded"`

                - `BetaCodeExecutionResultBlockParam object`

                  - `type: "code_execution_result"`

                  - `content: array of BetaCodeExecutionOutputBlockParam`

                    - `type: "code_execution_output"`

                    - `file_id: string`

                  - `return_code: number`

                  - `stderr: string`

                  - `stdout: string`

                - `BetaEncryptedCodeExecutionResultBlockParam object`

                  The output and exit code of Python code that Claude ran with the code execution tool, with standard output in encrypted form, sent back in a later request.

                  - `type: "encrypted_code_execution_result"`

                  - `content: array of BetaCodeExecutionOutputBlockParam`

                    - `type: "code_execution_output"`

                    - `file_id: string`

                  - `encrypted_stdout: string`

                  - `return_code: number`

                  - `stderr: string`

              - `tool_use_id: string`

                pattern: ^srvtoolu_[a-zA-Z0-9_]+$

              - `cache_control: optional BetaCacheControlEphemeral or null`

                Create a cache control breakpoint at this content block.

            - `BetaBashCodeExecutionToolResultBlockParam object`

              - `type: "bash_code_execution_tool_result"`

              - `content: BetaBashCodeExecutionToolResultErrorParam or BetaBashCodeExecutionResultBlockParam`

                - `BetaBashCodeExecutionToolResultErrorParam object`

                  - `type: "bash_code_execution_tool_result_error"`

                  - `error_code: "invalid_tool_input" or "unavailable" or "too_many_requests" or 2 more`

                    - `"invalid_tool_input"`

                    - `"unavailable"`

                    - `"too_many_requests"`

                    - `"execution_time_exceeded"`

                    - `"output_file_too_large"`

                - `BetaBashCodeExecutionResultBlockParam object`

                  - `type: "bash_code_execution_result"`

                  - `content: array of BetaBashCodeExecutionOutputBlockParam`

                    - `type: "bash_code_execution_output"`

                    - `file_id: string`

                  - `return_code: number`

                  - `stderr: string`

                  - `stdout: string`

              - `tool_use_id: string`

                pattern: ^srvtoolu_[a-zA-Z0-9_]+$

              - `cache_control: optional BetaCacheControlEphemeral or null`

                Create a cache control breakpoint at this content block.

            - `BetaTextEditorCodeExecutionToolResultBlockParam object`

              - `type: "text_editor_code_execution_tool_result"`

              - `content: BetaTextEditorCodeExecutionToolResultErrorParam or BetaTextEditorCodeExecutionViewResultBlockParam or BetaTextEditorCodeExecutionCreateResultBlockParam or BetaTextEditorCodeExecutionStrReplaceResultBlockParam`

                - `BetaTextEditorCodeExecutionToolResultErrorParam object`

                  - `type: "text_editor_code_execution_tool_result_error"`

                  - `error_code: "invalid_tool_input" or "unavailable" or "too_many_requests" or 2 more`

                    - `"invalid_tool_input"`

                    - `"unavailable"`

                    - `"too_many_requests"`

                    - `"execution_time_exceeded"`

                    - `"file_not_found"`

                  - `error_message: optional string or null`

                - `BetaTextEditorCodeExecutionViewResultBlockParam object`

                  - `type: "text_editor_code_execution_view_result"`

                  - `content: string`

                  - `file_type: "text" or "image" or "pdf"`

                    - `"text"`

                    - `"image"`

                    - `"pdf"`

                  - `num_lines: optional number or null`

                  - `start_line: optional number or null`

                  - `total_lines: optional number or null`

                - `BetaTextEditorCodeExecutionCreateResultBlockParam object`

                  - `type: "text_editor_code_execution_create_result"`

                  - `is_file_update: boolean`

                - `BetaTextEditorCodeExecutionStrReplaceResultBlockParam object`

                  - `type: "text_editor_code_execution_str_replace_result"`

                  - `lines: optional array of string or null`

                  - `new_lines: optional number or null`

                  - `new_start: optional number or null`

                  - `old_lines: optional number or null`

                  - `old_start: optional number or null`

              - `tool_use_id: string`

                pattern: ^srvtoolu_[a-zA-Z0-9_]+$

              - `cache_control: optional BetaCacheControlEphemeral or null`

                Create a cache control breakpoint at this content block.

            - `BetaToolSearchToolResultBlockParam object`

              - `type: "tool_search_tool_result"`

              - `content: BetaToolSearchToolResultErrorParam or BetaToolSearchToolSearchResultBlockParam`

                - `BetaToolSearchToolResultErrorParam object`

                  - `type: "tool_search_tool_result_error"`

                  - `error_code: "invalid_tool_input" or "unavailable" or "too_many_requests" or "execution_time_exceeded"`

                    - `"invalid_tool_input"`

                    - `"unavailable"`

                    - `"too_many_requests"`

                    - `"execution_time_exceeded"`

                  - `error_message: optional string or null`

                - `BetaToolSearchToolSearchResultBlockParam object`

                  - `type: "tool_search_tool_search_result"`

                  - `tool_references: array of BetaToolReferenceBlockParam`

                    - `type: "tool_reference"`

                    - `tool_name: string`

                      minLength: 1, maxLength: 256, pattern: ^[a-zA-Z0-9_-]{1,256}$

                    - `cache_control: optional BetaCacheControlEphemeral or null`

                      Create a cache control breakpoint at this content block.

              - `tool_use_id: string`

                pattern: ^srvtoolu_[a-zA-Z0-9_]+$

              - `cache_control: optional BetaCacheControlEphemeral or null`

                Create a cache control breakpoint at this content block.

            - `BetaMCPToolUseBlockParam object`

              - `type: "mcp_tool_use"`

              - `id: string`

                pattern: ^[a-zA-Z0-9_-]+$

              - `input: map[unknown]`

              - `name: string`

              - `server_name: string`

                The name of the MCP server

              - `cache_control: optional BetaCacheControlEphemeral or null`

                Create a cache control breakpoint at this content block.

            - `BetaRequestMCPToolResultBlockParam object`

              - `type: "mcp_tool_result"`

              - `tool_use_id: string`

                pattern: ^[a-zA-Z0-9_-]+$

              - `cache_control: optional BetaCacheControlEphemeral or null`

                Create a cache control breakpoint at this content block.

              - `content: optional string or array of BetaMCPToolResultContentParam`

                - `string`

                - `BetaMCPToolResultBlockParamContent = array of BetaMCPToolResultContentParam`

                  - `BetaTextBlockParam object`

                  - `BetaMCPToolResultImageBlockParam object`

                    An image from an MCP tool's result, sent back from an earlier response.

                    - `type: "image"`

                    - `source: BetaBase64ImageSource`

                      The image's media type and base64 data.

                      - `BetaBase64ImageSource object`

                    - `transformations: optional BetaImageTransformationsParam or null`

                      Configures the transformations the server applies to this image before the model observes it.

              - `is_error: optional boolean`

            - `BetaContainerUploadBlockParam object`

              A content block that represents a file to be uploaded to the container
              Files uploaded via this block will be available in the container's input directory.

              - `type: "container_upload"`

              - `file_id: string`

              - `cache_control: optional BetaCacheControlEphemeral or null`

                Create a cache control breakpoint at this content block.

            - `BetaCompactionBlockParam object`

              A compaction block containing summary of previous context.

              Users should round-trip these blocks from responses to subsequent requests
              to maintain context across compaction boundaries.

              When content is None, the block represents a failed compaction. The server
              treats these as no-ops. Empty string content is not allowed.

              - `type: "compaction"`

              - `cache_control: optional BetaCacheControlEphemeral or null`

                Create a cache control breakpoint at this content block.

              - `content: optional string or null`

                Summary of previously compacted content, or null if compaction failed

              - `encrypted_content: optional string or null`

                Opaque metadata from prior compaction, to be round-tripped verbatim

              - `signature: optional string or null`

                The block's signature as returned, to be sent back verbatim

              - `tool_changes: optional array of BetaRequestToolAdditionBlock or BetaRequestToolRemovalBlock or null`

                The tool changes of the compacted range, as the server returned them on this block: the `tool_addition` and `tool_removal` entries that take the request's `tools` to the tool set in effect at the end of the range. Send them back unchanged with the block.

                - `BetaRequestToolAdditionBlock object`

                  Mid-conversation directive to make a tool available.

                  `tool` is a reference to a tool (or MCP toolset) declared in the
                  request's `tools`. Under the `inline-tools-2026-09-15` beta it may
                  instead be a reference to a tool defined earlier in `messages`, or a
                  `tool_definition` object that carries an inline tool definition in
                  `definition` (the same object a `tools` entry holds). An `mcp_toolset`
                  definition also requires `mcp-client-2026-09-15` or a later MCP beta. The tool is
                  offered to the model from this point in the conversation onward.

                  - `type: "tool_addition"`

                  - `tool: BetaToolChangeToolReference or BetaToolChangeMCPToolReference or BetaToolChangeMCPToolsetReference or BetaToolChangeToolDefinitionParam`

                    - `BetaToolChangeToolReference object`

                      Reference to a single tool, by the name the model uses to call it: a
                      tool declared in `tools` or defined by an earlier `tool_addition`
                      block. Does not accept the composed `{server}_{name}` form the server
                      assigns to MCP-resolved tools; use `mcp_tool_reference` or
                      `mcp_toolset_reference` for those.

                      - `type: "tool_reference"`

                      - `name: string`

                        pattern: ^[a-zA-Z0-9_-]{1,128}$

                    - `BetaToolChangeMCPToolReference object`

                      Reference to a single MCP tool by its server and remote name; the
                      same `server_name`/`name` pair `mcp_tool_use` carries.

                      - `type: "mcp_tool_reference"`

                      - `name: string`

                      - `server_name: string`

                    - `BetaToolChangeMCPToolsetReference object`

                      Reference to every tool in the named MCP server's toolset.

                      - `type: "mcp_toolset_reference"`

                      - `server_name: string`

                    - `BetaToolChangeToolDefinitionParam object`

                      A tool defined by value: `definition` is a `tools` entry (any kind
                      `tools` accepts, an MCP toolset included). An `mcp_toolset` given here
                      also requires `mcp-client-2026-09-15` or a later MCP beta.

                      - `type: "tool_definition"`

                      - `definition: BetaToolUnion`

                        - `BetaTool object`

                          - `type: optional "custom" or null`

                          - `input_schema: object`

                            [JSON schema](https://json-schema.org/draft/2020-12) for this tool's input.

                            This defines the shape of the `input` that your tool accepts and that the model will produce.

                            - `type: "object"`

                            - `properties: optional map[unknown] or null`

                            - `required: optional array of string or null`

                          - `name: string`

                            Name of the tool.

                            This is how the tool will be called by the model and in `tool_use` blocks.

                            minLength: 1, maxLength: 128, pattern: ^[a-zA-Z0-9_-]{1,128}$

                          - `allowed_callers: optional array of "direct" or "code_execution_20250825" or "code_execution_20260120" or "code_execution_20260521"`

                            - `"direct"`

                            - `"code_execution_20250825"`

                            - `"code_execution_20260120"`

                            - `"code_execution_20260521"`

                          - `cache_control: optional BetaCacheControlEphemeral or null`

                            Create a cache control breakpoint at this content block.

                          - `defer_loading: optional boolean`

                            If true, tool will not be included in initial system prompt. Only loaded when returned via tool_reference from tool search.

                          - `description: optional string`

                            Description of what this tool does.

                            Tool descriptions should be as detailed as possible. The more information that the model has about what the tool is and how to use it, the better it will perform. You can use natural language descriptions to reinforce important aspects of the tool input JSON schema.

                          - `eager_input_streaming: optional boolean or null`

                            Enable eager input streaming for this tool. When true, tool input parameters will be streamed incrementally as they are generated, and types will be inferred on-the-fly rather than buffering the full JSON output. When false, streaming is disabled for this tool even if the fine-grained-tool-streaming beta is active. When null (default), uses the default behavior based on beta headers.

                          - `input_examples: optional array of map[unknown]`

                          - `strict: optional boolean`

                            When true, guarantees schema validation on tool names and inputs

                        - `BetaToolBash20241022 object`

                          - `type: "bash_20241022"`

                          - `name: "bash"`

                            Name of the tool.

                            This is how the tool will be called by the model and in `tool_use` blocks.

                          - `allowed_callers: optional array of "direct" or "code_execution_20250825" or "code_execution_20260120" or "code_execution_20260521"`

                            - `"direct"`

                            - `"code_execution_20250825"`

                            - `"code_execution_20260120"`

                            - `"code_execution_20260521"`

                          - `cache_control: optional BetaCacheControlEphemeral or null`

                            Create a cache control breakpoint at this content block.

                          - `defer_loading: optional boolean`

                            If true, tool will not be included in initial system prompt. Only loaded when returned via tool_reference from tool search.

                          - `input_examples: optional array of map[unknown]`

                          - `strict: optional boolean`

                            When true, guarantees schema validation on tool names and inputs

                        - `BetaToolBash20250124 object`

                          - `type: "bash_20250124"`

                          - `name: "bash"`

                            Name of the tool.

                            This is how the tool will be called by the model and in `tool_use` blocks.

                          - `allowed_callers: optional array of "direct" or "code_execution_20250825" or "code_execution_20260120" or "code_execution_20260521"`

                            - `"direct"`

                            - `"code_execution_20250825"`

                            - `"code_execution_20260120"`

                            - `"code_execution_20260521"`

                          - `cache_control: optional BetaCacheControlEphemeral or null`

                            Create a cache control breakpoint at this content block.

                          - `defer_loading: optional boolean`

                            If true, tool will not be included in initial system prompt. Only loaded when returned via tool_reference from tool search.

                          - `input_examples: optional array of map[unknown]`

                          - `strict: optional boolean`

                            When true, guarantees schema validation on tool names and inputs

                        - `BetaCodeExecutionTool20250522 object`

                          - `type: "code_execution_20250522"`

                          - `name: "code_execution"`

                            Name of the tool.

                            This is how the tool will be called by the model and in `tool_use` blocks.

                          - `allowed_callers: optional array of "direct" or "code_execution_20250825" or "code_execution_20260120" or "code_execution_20260521"`

                            - `"direct"`

                            - `"code_execution_20250825"`

                            - `"code_execution_20260120"`

                            - `"code_execution_20260521"`

                          - `cache_control: optional BetaCacheControlEphemeral or null`

                            Create a cache control breakpoint at this content block.

                          - `defer_loading: optional boolean`

                            If true, tool will not be included in initial system prompt. Only loaded when returned via tool_reference from tool search.

                          - `strict: optional boolean`

                            When true, guarantees schema validation on tool names and inputs

                        - `BetaCodeExecutionTool20250825 object`

                          - `type: "code_execution_20250825"`

                          - `name: "code_execution"`

                            Name of the tool.

                            This is how the tool will be called by the model and in `tool_use` blocks.

                          - `allowed_callers: optional array of "direct" or "code_execution_20250825" or "code_execution_20260120" or "code_execution_20260521"`

                            - `"direct"`

                            - `"code_execution_20250825"`

                            - `"code_execution_20260120"`

                            - `"code_execution_20260521"`

                          - `cache_control: optional BetaCacheControlEphemeral or null`

                            Create a cache control breakpoint at this content block.

                          - `defer_loading: optional boolean`

                            If true, tool will not be included in initial system prompt. Only loaded when returned via tool_reference from tool search.

                          - `strict: optional boolean`

                            When true, guarantees schema validation on tool names and inputs

                        - `BetaCodeExecutionTool20260120 object`

                          A `tools` entry for the code execution tool, version `code_execution_20260120`. It adds REPL state persistence to version `code_execution_20250825`.

                          REPL state persistence applies with programmatic tool calling. With it, the Python interpreter state, such as variable bindings, persists across requests that reuse the container.

                          See the [code execution tool guide](https://platform.claude.com/docs/en/agents-and-tools/tool-use/code-execution-tool?sdk=http#tool-versions) to learn what each tool version adds.

                          - `type: "code_execution_20260120"`

                          - `name: "code_execution"`

                            Name of the tool.

                            This is how the tool will be called by the model and in `tool_use` blocks.

                          - `allowed_callers: optional array of "direct" or "code_execution_20250825" or "code_execution_20260120" or "code_execution_20260521"`

                            - `"direct"`

                            - `"code_execution_20250825"`

                            - `"code_execution_20260120"`

                            - `"code_execution_20260521"`

                          - `cache_control: optional BetaCacheControlEphemeral or null`

                            Create a cache control breakpoint at this content block.

                          - `defer_loading: optional boolean`

                            If true, tool will not be included in initial system prompt. Only loaded when returned via tool_reference from tool search.

                          - `strict: optional boolean`

                            When true, guarantees schema validation on tool names and inputs

                        - `BetaCodeExecutionTool20260521 object`

                          Code execution tool with REPL state persistence.

                          - `type: "code_execution_20260521"`

                          - `name: "code_execution"`

                            Name of the tool.

                            This is how the tool will be called by the model and in `tool_use` blocks.

                          - `allowed_callers: optional array of "direct" or "code_execution_20250825" or "code_execution_20260120" or "code_execution_20260521"`

                            - `"direct"`

                            - `"code_execution_20250825"`

                            - `"code_execution_20260120"`

                            - `"code_execution_20260521"`

                          - `cache_control: optional BetaCacheControlEphemeral or null`

                            Create a cache control breakpoint at this content block.

                          - `defer_loading: optional boolean`

                            If true, tool will not be included in initial system prompt. Only loaded when returned via tool_reference from tool search.

                          - `strict: optional boolean`

                            When true, guarantees schema validation on tool names and inputs

                        - `BetaBrowserToolset20260801 object`

                          The browser toolset: a single `tools[]` entry (carrying no
                          `name`) that declares the browser tool family. The model is served
                          the family's tool with any members disabled via `configs` removed
                          from its schema.

                          - `type: "browser_toolset_20260801"`

                          - `cache_control: optional BetaCacheControlEphemeral or null`

                            Create a cache control breakpoint at this content block.

                          - `configs: optional BetaBrowserToolsetConfigs or null`

                            Sparse per-member overrides, keyed by member name. Absent, null, and {} are equivalent; a member's defaults apply wherever its key is absent.

                            - `type: optional BetaBrowserTypeConfig or null`

                              `type`'s config overrides.

                              - `defer_loading: optional boolean or null`

                                Defer loading for this member. Must resolve to the same value on every enabled member of the toolset.

                              - `enabled: optional boolean or null`

                                Whether this member is offered to the model. Default is per member, per the toolset's documentation. A member whose enabled resolves false is withheld from the served schema.

                            - `close_tab: optional BetaBrowserCloseTabConfig or null`

                              `close_tab`'s config overrides.

                              - `defer_loading: optional boolean or null`

                                Defer loading for this member. Must resolve to the same value on every enabled member of the toolset.

                              - `enabled: optional boolean or null`

                                Whether this member is offered to the model. Default is per member, per the toolset's documentation. A member whose enabled resolves false is withheld from the served schema.

                            - `double_click: optional BetaBrowserDoubleClickConfig or null`

                              `double_click`'s config overrides.

                              - `defer_loading: optional boolean or null`

                                Defer loading for this member. Must resolve to the same value on every enabled member of the toolset.

                              - `enabled: optional boolean or null`

                                Whether this member is offered to the model. Default is per member, per the toolset's documentation. A member whose enabled resolves false is withheld from the served schema.

                            - `file_upload: optional BetaBrowserFileUploadConfig or null`

                              `file_upload`'s config overrides.

                              - `defer_loading: optional boolean or null`

                                Defer loading for this member. Must resolve to the same value on every enabled member of the toolset.

                              - `enabled: optional boolean or null`

                                Whether this member is offered to the model. Default is per member, per the toolset's documentation. A member whose enabled resolves false is withheld from the served schema.

                            - `find: optional BetaBrowserFindConfig or null`

                              `find`'s config overrides.

                              - `defer_loading: optional boolean or null`

                                Defer loading for this member. Must resolve to the same value on every enabled member of the toolset.

                              - `enabled: optional boolean or null`

                                Whether this member is offered to the model. Default is per member, per the toolset's documentation. A member whose enabled resolves false is withheld from the served schema.

                            - `form_input: optional BetaBrowserFormInputConfig or null`

                              `form_input`'s config overrides.

                              - `defer_loading: optional boolean or null`

                                Defer loading for this member. Must resolve to the same value on every enabled member of the toolset.

                              - `enabled: optional boolean or null`

                                Whether this member is offered to the model. Default is per member, per the toolset's documentation. A member whose enabled resolves false is withheld from the served schema.

                            - `get_page_text: optional BetaBrowserGetPageTextConfig or null`

                              `get_page_text`'s config overrides.

                              - `defer_loading: optional boolean or null`

                                Defer loading for this member. Must resolve to the same value on every enabled member of the toolset.

                              - `enabled: optional boolean or null`

                                Whether this member is offered to the model. Default is per member, per the toolset's documentation. A member whose enabled resolves false is withheld from the served schema.

                            - `hold_key: optional BetaBrowserHoldKeyConfig or null`

                              `hold_key`'s config overrides.

                              - `defer_loading: optional boolean or null`

                                Defer loading for this member. Must resolve to the same value on every enabled member of the toolset.

                              - `enabled: optional boolean or null`

                                Whether this member is offered to the model. Default is per member, per the toolset's documentation. A member whose enabled resolves false is withheld from the served schema.

                            - `hover: optional BetaBrowserHoverConfig or null`

                              `hover`'s config overrides.

                              - `defer_loading: optional boolean or null`

                                Defer loading for this member. Must resolve to the same value on every enabled member of the toolset.

                              - `enabled: optional boolean or null`

                                Whether this member is offered to the model. Default is per member, per the toolset's documentation. A member whose enabled resolves false is withheld from the served schema.

                            - `javascript_exec: optional BetaBrowserJavaScriptExecConfig or null`

                              `javascript_exec`'s config overrides.

                              - `defer_loading: optional boolean or null`

                                Defer loading for this member. Must resolve to the same value on every enabled member of the toolset.

                              - `enabled: optional boolean or null`

                                Whether this member is offered to the model. Default is per member, per the toolset's documentation. A member whose enabled resolves false is withheld from the served schema.

                            - `key: optional BetaBrowserKeyConfig or null`

                              `key`'s config overrides.

                              - `defer_loading: optional boolean or null`

                                Defer loading for this member. Must resolve to the same value on every enabled member of the toolset.

                              - `enabled: optional boolean or null`

                                Whether this member is offered to the model. Default is per member, per the toolset's documentation. A member whose enabled resolves false is withheld from the served schema.

                            - `left_click: optional BetaBrowserLeftClickConfig or null`

                              `left_click`'s config overrides.

                              - `defer_loading: optional boolean or null`

                                Defer loading for this member. Must resolve to the same value on every enabled member of the toolset.

                              - `enabled: optional boolean or null`

                                Whether this member is offered to the model. Default is per member, per the toolset's documentation. A member whose enabled resolves false is withheld from the served schema.

                            - `left_click_drag: optional BetaBrowserLeftClickDragConfig or null`

                              `left_click_drag`'s config overrides.

                              - `defer_loading: optional boolean or null`

                                Defer loading for this member. Must resolve to the same value on every enabled member of the toolset.

                              - `enabled: optional boolean or null`

                                Whether this member is offered to the model. Default is per member, per the toolset's documentation. A member whose enabled resolves false is withheld from the served schema.

                            - `left_mouse_down: optional BetaBrowserLeftMouseDownConfig or null`

                              `left_mouse_down`'s config overrides.

                              - `defer_loading: optional boolean or null`

                                Defer loading for this member. Must resolve to the same value on every enabled member of the toolset.

                              - `enabled: optional boolean or null`

                                Whether this member is offered to the model. Default is per member, per the toolset's documentation. A member whose enabled resolves false is withheld from the served schema.

                            - `left_mouse_up: optional BetaBrowserLeftMouseUpConfig or null`

                              `left_mouse_up`'s config overrides.

                              - `defer_loading: optional boolean or null`

                                Defer loading for this member. Must resolve to the same value on every enabled member of the toolset.

                              - `enabled: optional boolean or null`

                                Whether this member is offered to the model. Default is per member, per the toolset's documentation. A member whose enabled resolves false is withheld from the served schema.

                            - `list_tabs: optional BetaBrowserListTabsConfig or null`

                              `list_tabs`'s config overrides.

                              - `defer_loading: optional boolean or null`

                                Defer loading for this member. Must resolve to the same value on every enabled member of the toolset.

                              - `enabled: optional boolean or null`

                                Whether this member is offered to the model. Default is per member, per the toolset's documentation. A member whose enabled resolves false is withheld from the served schema.

                            - `middle_click: optional BetaBrowserMiddleClickConfig or null`

                              `middle_click`'s config overrides.

                              - `defer_loading: optional boolean or null`

                                Defer loading for this member. Must resolve to the same value on every enabled member of the toolset.

                              - `enabled: optional boolean or null`

                                Whether this member is offered to the model. Default is per member, per the toolset's documentation. A member whose enabled resolves false is withheld from the served schema.

                            - `mouse_move: optional BetaBrowserMouseMoveConfig or null`

                              `mouse_move`'s config overrides.

                              - `defer_loading: optional boolean or null`

                                Defer loading for this member. Must resolve to the same value on every enabled member of the toolset.

                              - `enabled: optional boolean or null`

                                Whether this member is offered to the model. Default is per member, per the toolset's documentation. A member whose enabled resolves false is withheld from the served schema.

                            - `navigate: optional BetaBrowserNavigateConfig or null`

                              `navigate`'s config overrides.

                              - `defer_loading: optional boolean or null`

                                Defer loading for this member. Must resolve to the same value on every enabled member of the toolset.

                              - `enabled: optional boolean or null`

                                Whether this member is offered to the model. Default is per member, per the toolset's documentation. A member whose enabled resolves false is withheld from the served schema.

                            - `new_tab: optional BetaBrowserNewTabConfig or null`

                              `new_tab`'s config overrides.

                              - `defer_loading: optional boolean or null`

                                Defer loading for this member. Must resolve to the same value on every enabled member of the toolset.

                              - `enabled: optional boolean or null`

                                Whether this member is offered to the model. Default is per member, per the toolset's documentation. A member whose enabled resolves false is withheld from the served schema.

                            - `read_console: optional BetaBrowserReadConsoleConfig or null`

                              `read_console`'s config overrides.

                              - `defer_loading: optional boolean or null`

                                Defer loading for this member. Must resolve to the same value on every enabled member of the toolset.

                              - `enabled: optional boolean or null`

                                Whether this member is offered to the model. Default is per member, per the toolset's documentation. A member whose enabled resolves false is withheld from the served schema.

                            - `read_network: optional BetaBrowserReadNetworkConfig or null`

                              `read_network`'s config overrides.

                              - `defer_loading: optional boolean or null`

                                Defer loading for this member. Must resolve to the same value on every enabled member of the toolset.

                              - `enabled: optional boolean or null`

                                Whether this member is offered to the model. Default is per member, per the toolset's documentation. A member whose enabled resolves false is withheld from the served schema.

                            - `read_page: optional BetaBrowserReadPageConfig or null`

                              `read_page`'s config overrides.

                              - `defer_loading: optional boolean or null`

                                Defer loading for this member. Must resolve to the same value on every enabled member of the toolset.

                              - `enabled: optional boolean or null`

                                Whether this member is offered to the model. Default is per member, per the toolset's documentation. A member whose enabled resolves false is withheld from the served schema.

                            - `right_click: optional BetaBrowserRightClickConfig or null`

                              `right_click`'s config overrides.

                              - `defer_loading: optional boolean or null`

                                Defer loading for this member. Must resolve to the same value on every enabled member of the toolset.

                              - `enabled: optional boolean or null`

                                Whether this member is offered to the model. Default is per member, per the toolset's documentation. A member whose enabled resolves false is withheld from the served schema.

                            - `screenshot: optional BetaBrowserScreenshotConfig or null`

                              `screenshot`'s config overrides.

                              - `defer_loading: optional boolean or null`

                                Defer loading for this member. Must resolve to the same value on every enabled member of the toolset.

                              - `enabled: optional boolean or null`

                                Whether this member is offered to the model. Default is per member, per the toolset's documentation. A member whose enabled resolves false is withheld from the served schema.

                            - `scroll: optional BetaBrowserScrollConfig or null`

                              `scroll`'s config overrides.

                              - `defer_loading: optional boolean or null`

                                Defer loading for this member. Must resolve to the same value on every enabled member of the toolset.

                              - `enabled: optional boolean or null`

                                Whether this member is offered to the model. Default is per member, per the toolset's documentation. A member whose enabled resolves false is withheld from the served schema.

                            - `scroll_to: optional BetaBrowserScrollToConfig or null`

                              `scroll_to`'s config overrides.

                              - `defer_loading: optional boolean or null`

                                Defer loading for this member. Must resolve to the same value on every enabled member of the toolset.

                              - `enabled: optional boolean or null`

                                Whether this member is offered to the model. Default is per member, per the toolset's documentation. A member whose enabled resolves false is withheld from the served schema.

                            - `switch_tab: optional BetaBrowserSwitchTabConfig or null`

                              `switch_tab`'s config overrides.

                              - `defer_loading: optional boolean or null`

                                Defer loading for this member. Must resolve to the same value on every enabled member of the toolset.

                              - `enabled: optional boolean or null`

                                Whether this member is offered to the model. Default is per member, per the toolset's documentation. A member whose enabled resolves false is withheld from the served schema.

                            - `triple_click: optional BetaBrowserTripleClickConfig or null`

                              `triple_click`'s config overrides.

                              - `defer_loading: optional boolean or null`

                                Defer loading for this member. Must resolve to the same value on every enabled member of the toolset.

                              - `enabled: optional boolean or null`

                                Whether this member is offered to the model. Default is per member, per the toolset's documentation. A member whose enabled resolves false is withheld from the served schema.

                            - `wait: optional BetaBrowserWaitConfig or null`

                              `wait`'s config overrides.

                              - `defer_loading: optional boolean or null`

                                Defer loading for this member. Must resolve to the same value on every enabled member of the toolset.

                              - `enabled: optional boolean or null`

                                Whether this member is offered to the model. Default is per member, per the toolset's documentation. A member whose enabled resolves false is withheld from the served schema.

                            - `zoom: optional BetaBrowserZoomConfig or null`

                              `zoom`'s config overrides.

                              - `defer_loading: optional boolean or null`

                                Defer loading for this member. Must resolve to the same value on every enabled member of the toolset.

                              - `enabled: optional boolean or null`

                                Whether this member is offered to the model. Default is per member, per the toolset's documentation. A member whose enabled resolves false is withheld from the served schema.

                        - `BetaToolComputerUse20241022 object`

                          - `type: "computer_20241022"`

                          - `display_height_px: number`

                            The height of the display in pixels.

                            minimum: 1

                          - `display_width_px: number`

                            The width of the display in pixels.

                            minimum: 1

                          - `name: "computer"`

                            Name of the tool.

                            This is how the tool will be called by the model and in `tool_use` blocks.

                          - `allowed_callers: optional array of "direct" or "code_execution_20250825" or "code_execution_20260120" or "code_execution_20260521"`

                            - `"direct"`

                            - `"code_execution_20250825"`

                            - `"code_execution_20260120"`

                            - `"code_execution_20260521"`

                          - `cache_control: optional BetaCacheControlEphemeral or null`

                            Create a cache control breakpoint at this content block.

                          - `defer_loading: optional boolean`

                            If true, tool will not be included in initial system prompt. Only loaded when returned via tool_reference from tool search.

                          - `display_number: optional number or null`

                            The X11 display number (e.g. 0, 1) for the display.

                            minimum: 0

                          - `input_examples: optional array of map[unknown]`

                          - `strict: optional boolean`

                            When true, guarantees schema validation on tool names and inputs

                        - `BetaMemoryTool20250818 object`

                          - `type: "memory_20250818"`

                          - `name: "memory"`

                            Name of the tool.

                            This is how the tool will be called by the model and in `tool_use` blocks.

                          - `allowed_callers: optional array of "direct" or "code_execution_20250825" or "code_execution_20260120" or "code_execution_20260521"`

                            - `"direct"`

                            - `"code_execution_20250825"`

                            - `"code_execution_20260120"`

                            - `"code_execution_20260521"`

                          - `cache_control: optional BetaCacheControlEphemeral or null`

                            Create a cache control breakpoint at this content block.

                          - `defer_loading: optional boolean`

                            If true, tool will not be included in initial system prompt. Only loaded when returned via tool_reference from tool search.

                          - `input_examples: optional array of map[unknown]`

                          - `strict: optional boolean`

                            When true, guarantees schema validation on tool names and inputs

                        - `BetaToolComputerUse20250124 object`

                          - `type: "computer_20250124"`

                          - `display_height_px: number`

                            The height of the display in pixels.

                            minimum: 1

                          - `display_width_px: number`

                            The width of the display in pixels.

                            minimum: 1

                          - `name: "computer"`

                            Name of the tool.

                            This is how the tool will be called by the model and in `tool_use` blocks.

                          - `allowed_callers: optional array of "direct" or "code_execution_20250825" or "code_execution_20260120" or "code_execution_20260521"`

                            - `"direct"`

                            - `"code_execution_20250825"`

                            - `"code_execution_20260120"`

                            - `"code_execution_20260521"`

                          - `cache_control: optional BetaCacheControlEphemeral or null`

                            Create a cache control breakpoint at this content block.

                          - `defer_loading: optional boolean`

                            If true, tool will not be included in initial system prompt. Only loaded when returned via tool_reference from tool search.

                          - `display_number: optional number or null`

                            The X11 display number (e.g. 0, 1) for the display.

                            minimum: 0

                          - `input_examples: optional array of map[unknown]`

                          - `strict: optional boolean`

                            When true, guarantees schema validation on tool names and inputs

                        - `BetaToolTextEditor20241022 object`

                          - `type: "text_editor_20241022"`

                          - `name: "str_replace_editor"`

                            Name of the tool.

                            This is how the tool will be called by the model and in `tool_use` blocks.

                          - `allowed_callers: optional array of "direct" or "code_execution_20250825" or "code_execution_20260120" or "code_execution_20260521"`

                            - `"direct"`

                            - `"code_execution_20250825"`

                            - `"code_execution_20260120"`

                            - `"code_execution_20260521"`

                          - `cache_control: optional BetaCacheControlEphemeral or null`

                            Create a cache control breakpoint at this content block.

                          - `defer_loading: optional boolean`

                            If true, tool will not be included in initial system prompt. Only loaded when returned via tool_reference from tool search.

                          - `input_examples: optional array of map[unknown]`

                          - `strict: optional boolean`

                            When true, guarantees schema validation on tool names and inputs

                        - `BetaToolComputerUse20251124 object`

                          - `type: "computer_20251124"`

                          - `display_height_px: number`

                            The height of the display in pixels.

                            minimum: 1

                          - `display_width_px: number`

                            The width of the display in pixels.

                            minimum: 1

                          - `name: "computer"`

                            Name of the tool.

                            This is how the tool will be called by the model and in `tool_use` blocks.

                          - `allowed_callers: optional array of "direct" or "code_execution_20250825" or "code_execution_20260120" or "code_execution_20260521"`

                            - `"direct"`

                            - `"code_execution_20250825"`

                            - `"code_execution_20260120"`

                            - `"code_execution_20260521"`

                          - `cache_control: optional BetaCacheControlEphemeral or null`

                            Create a cache control breakpoint at this content block.

                          - `defer_loading: optional boolean`

                            If true, tool will not be included in initial system prompt. Only loaded when returned via tool_reference from tool search.

                          - `display_number: optional number or null`

                            The X11 display number (e.g. 0, 1) for the display.

                            minimum: 0

                          - `enable_zoom: optional boolean`

                            Whether to enable an action to take a zoomed-in screenshot of the screen.

                          - `input_examples: optional array of map[unknown]`

                          - `strict: optional boolean`

                            When true, guarantees schema validation on tool names and inputs

                        - `BetaComputerToolset20260801 object`

                          The computer toolset: a single `tools[]` entry (carrying no
                          `name`) that declares the computer tool family. The model is
                          served the family's tool with any members disabled via `configs`
                          removed from its schema. Every member is enabled by default, zoom
                          included. The single-tool options `display_number` and
                          `enable_zoom` are not fields of a toolset entry — it carries only
                          `type`, `configs`, and `cache_control`; zoom is controlled
                          via `configs.zoom.enabled`.

                          - `type: "computer_toolset_20260801"`

                          - `cache_control: optional BetaCacheControlEphemeral or null`

                            Create a cache control breakpoint at this content block.

                          - `configs: optional BetaComputerToolsetConfigs or null`

                            Sparse per-member overrides, keyed by member name. Absent, null, and {} are equivalent; a member's defaults apply wherever its key is absent.

                            - `type: optional BetaComputerTypeConfig or null`

                              `type`'s config overrides.

                              - `defer_loading: optional boolean or null`

                                Defer loading for this member. Must resolve to the same value on every enabled member of the toolset.

                              - `enabled: optional boolean or null`

                                Whether this member is offered to the model. Default is per member, per the toolset's documentation. A member whose enabled resolves false is withheld from the served schema.

                            - `cursor_position: optional BetaComputerCursorPositionConfig or null`

                              `cursor_position`'s config overrides.

                              - `defer_loading: optional boolean or null`

                                Defer loading for this member. Must resolve to the same value on every enabled member of the toolset.

                              - `enabled: optional boolean or null`

                                Whether this member is offered to the model. Default is per member, per the toolset's documentation. A member whose enabled resolves false is withheld from the served schema.

                            - `double_click: optional BetaComputerDoubleClickConfig or null`

                              `double_click`'s config overrides.

                              - `defer_loading: optional boolean or null`

                                Defer loading for this member. Must resolve to the same value on every enabled member of the toolset.

                              - `enabled: optional boolean or null`

                                Whether this member is offered to the model. Default is per member, per the toolset's documentation. A member whose enabled resolves false is withheld from the served schema.

                            - `hold_key: optional BetaComputerHoldKeyConfig or null`

                              `hold_key`'s config overrides.

                              - `defer_loading: optional boolean or null`

                                Defer loading for this member. Must resolve to the same value on every enabled member of the toolset.

                              - `enabled: optional boolean or null`

                                Whether this member is offered to the model. Default is per member, per the toolset's documentation. A member whose enabled resolves false is withheld from the served schema.

                            - `key: optional BetaComputerKeyConfig or null`

                              `key`'s config overrides.

                              - `defer_loading: optional boolean or null`

                                Defer loading for this member. Must resolve to the same value on every enabled member of the toolset.

                              - `enabled: optional boolean or null`

                                Whether this member is offered to the model. Default is per member, per the toolset's documentation. A member whose enabled resolves false is withheld from the served schema.

                            - `left_click: optional BetaComputerLeftClickConfig or null`

                              `left_click`'s config overrides.

                              - `defer_loading: optional boolean or null`

                                Defer loading for this member. Must resolve to the same value on every enabled member of the toolset.

                              - `enabled: optional boolean or null`

                                Whether this member is offered to the model. Default is per member, per the toolset's documentation. A member whose enabled resolves false is withheld from the served schema.

                            - `left_click_drag: optional BetaComputerLeftClickDragConfig or null`

                              `left_click_drag`'s config overrides.

                              - `defer_loading: optional boolean or null`

                                Defer loading for this member. Must resolve to the same value on every enabled member of the toolset.

                              - `enabled: optional boolean or null`

                                Whether this member is offered to the model. Default is per member, per the toolset's documentation. A member whose enabled resolves false is withheld from the served schema.

                            - `left_mouse_down: optional BetaComputerLeftMouseDownConfig or null`

                              `left_mouse_down`'s config overrides.

                              - `defer_loading: optional boolean or null`

                                Defer loading for this member. Must resolve to the same value on every enabled member of the toolset.

                              - `enabled: optional boolean or null`

                                Whether this member is offered to the model. Default is per member, per the toolset's documentation. A member whose enabled resolves false is withheld from the served schema.

                            - `left_mouse_up: optional BetaComputerLeftMouseUpConfig or null`

                              `left_mouse_up`'s config overrides.

                              - `defer_loading: optional boolean or null`

                                Defer loading for this member. Must resolve to the same value on every enabled member of the toolset.

                              - `enabled: optional boolean or null`

                                Whether this member is offered to the model. Default is per member, per the toolset's documentation. A member whose enabled resolves false is withheld from the served schema.

                            - `middle_click: optional BetaComputerMiddleClickConfig or null`

                              `middle_click`'s config overrides.

                              - `defer_loading: optional boolean or null`

                                Defer loading for this member. Must resolve to the same value on every enabled member of the toolset.

                              - `enabled: optional boolean or null`

                                Whether this member is offered to the model. Default is per member, per the toolset's documentation. A member whose enabled resolves false is withheld from the served schema.

                            - `mouse_move: optional BetaComputerMouseMoveConfig or null`

                              `mouse_move`'s config overrides.

                              - `defer_loading: optional boolean or null`

                                Defer loading for this member. Must resolve to the same value on every enabled member of the toolset.

                              - `enabled: optional boolean or null`

                                Whether this member is offered to the model. Default is per member, per the toolset's documentation. A member whose enabled resolves false is withheld from the served schema.

                            - `right_click: optional BetaComputerRightClickConfig or null`

                              `right_click`'s config overrides.

                              - `defer_loading: optional boolean or null`

                                Defer loading for this member. Must resolve to the same value on every enabled member of the toolset.

                              - `enabled: optional boolean or null`

                                Whether this member is offered to the model. Default is per member, per the toolset's documentation. A member whose enabled resolves false is withheld from the served schema.

                            - `screenshot: optional BetaComputerScreenshotConfig or null`

                              `screenshot`'s config overrides.

                              - `defer_loading: optional boolean or null`

                                Defer loading for this member. Must resolve to the same value on every enabled member of the toolset.

                              - `enabled: optional boolean or null`

                                Whether this member is offered to the model. Default is per member, per the toolset's documentation. A member whose enabled resolves false is withheld from the served schema.

                            - `scroll: optional BetaComputerScrollConfig or null`

                              `scroll`'s config overrides.

                              - `defer_loading: optional boolean or null`

                                Defer loading for this member. Must resolve to the same value on every enabled member of the toolset.

                              - `enabled: optional boolean or null`

                                Whether this member is offered to the model. Default is per member, per the toolset's documentation. A member whose enabled resolves false is withheld from the served schema.

                            - `triple_click: optional BetaComputerTripleClickConfig or null`

                              `triple_click`'s config overrides.

                              - `defer_loading: optional boolean or null`

                                Defer loading for this member. Must resolve to the same value on every enabled member of the toolset.

                              - `enabled: optional boolean or null`

                                Whether this member is offered to the model. Default is per member, per the toolset's documentation. A member whose enabled resolves false is withheld from the served schema.

                            - `wait: optional BetaComputerWaitConfig or null`

                              `wait`'s config overrides.

                              - `defer_loading: optional boolean or null`

                                Defer loading for this member. Must resolve to the same value on every enabled member of the toolset.

                              - `enabled: optional boolean or null`

                                Whether this member is offered to the model. Default is per member, per the toolset's documentation. A member whose enabled resolves false is withheld from the served schema.

                            - `zoom: optional BetaComputerZoomConfig or null`

                              `zoom`'s config overrides.

                              - `defer_loading: optional boolean or null`

                                Defer loading for this member. Must resolve to the same value on every enabled member of the toolset.

                              - `enabled: optional boolean or null`

                                Whether this member is offered to the model. Default is per member, per the toolset's documentation. A member whose enabled resolves false is withheld from the served schema.

                        - `BetaToolTextEditor20250124 object`

                          - `type: "text_editor_20250124"`

                          - `name: "str_replace_editor"`

                            Name of the tool.

                            This is how the tool will be called by the model and in `tool_use` blocks.

                          - `allowed_callers: optional array of "direct" or "code_execution_20250825" or "code_execution_20260120" or "code_execution_20260521"`

                            - `"direct"`

                            - `"code_execution_20250825"`

                            - `"code_execution_20260120"`

                            - `"code_execution_20260521"`

                          - `cache_control: optional BetaCacheControlEphemeral or null`

                            Create a cache control breakpoint at this content block.

                          - `defer_loading: optional boolean`

                            If true, tool will not be included in initial system prompt. Only loaded when returned via tool_reference from tool search.

                          - `input_examples: optional array of map[unknown]`

                          - `strict: optional boolean`

                            When true, guarantees schema validation on tool names and inputs

                        - `BetaToolTextEditor20250429 object`

                          - `type: "text_editor_20250429"`

                          - `name: "str_replace_based_edit_tool"`

                            Name of the tool.

                            This is how the tool will be called by the model and in `tool_use` blocks.

                          - `allowed_callers: optional array of "direct" or "code_execution_20250825" or "code_execution_20260120" or "code_execution_20260521"`

                            - `"direct"`

                            - `"code_execution_20250825"`

                            - `"code_execution_20260120"`

                            - `"code_execution_20260521"`

                          - `cache_control: optional BetaCacheControlEphemeral or null`

                            Create a cache control breakpoint at this content block.

                          - `defer_loading: optional boolean`

                            If true, tool will not be included in initial system prompt. Only loaded when returned via tool_reference from tool search.

                          - `input_examples: optional array of map[unknown]`

                          - `strict: optional boolean`

                            When true, guarantees schema validation on tool names and inputs

                        - `BetaToolTextEditor20250728 object`

                          - `type: "text_editor_20250728"`

                          - `name: "str_replace_based_edit_tool"`

                            Name of the tool.

                            This is how the tool will be called by the model and in `tool_use` blocks.

                          - `allowed_callers: optional array of "direct" or "code_execution_20250825" or "code_execution_20260120" or "code_execution_20260521"`

                            - `"direct"`

                            - `"code_execution_20250825"`

                            - `"code_execution_20260120"`

                            - `"code_execution_20260521"`

                          - `cache_control: optional BetaCacheControlEphemeral or null`

                            Create a cache control breakpoint at this content block.

                          - `defer_loading: optional boolean`

                            If true, tool will not be included in initial system prompt. Only loaded when returned via tool_reference from tool search.

                          - `input_examples: optional array of map[unknown]`

                          - `max_characters: optional number or null`

                            Maximum number of characters to display when viewing a file. If not specified, defaults to displaying the full file.

                            minimum: 1

                          - `strict: optional boolean`

                            When true, guarantees schema validation on tool names and inputs

                        - `BetaWebSearchTool20250305 object`

                          - `type: "web_search_20250305"`

                          - `name: "web_search"`

                            Name of the tool.

                            This is how the tool will be called by the model and in `tool_use` blocks.

                          - `allowed_callers: optional array of "direct" or "code_execution_20250825" or "code_execution_20260120" or "code_execution_20260521"`

                            - `"direct"`

                            - `"code_execution_20250825"`

                            - `"code_execution_20260120"`

                            - `"code_execution_20260521"`

                          - `allowed_domains: optional array of string or null`

                            If provided, only these domains will be included in results. Cannot be used alongside `blocked_domains`.

                          - `blocked_domains: optional array of string or null`

                            If provided, these domains will never appear in results. Cannot be used alongside `allowed_domains`.

                          - `cache_control: optional BetaCacheControlEphemeral or null`

                            Create a cache control breakpoint at this content block.

                          - `defer_loading: optional boolean`

                            If true, tool will not be included in initial system prompt. Only loaded when returned via tool_reference from tool search.

                          - `max_uses: optional number or null`

                            Maximum number of times the tool can be used in the API request.

                            minimum: 1

                          - `strict: optional boolean`

                            When true, guarantees schema validation on tool names and inputs

                          - `user_location: optional BetaUserLocation or null`

                            Parameters for the user's location. Used to provide more relevant search results.

                            - `type: "approximate"`

                            - `city: optional string or null`

                              The city of the user.

                              minLength: 1, maxLength: 255

                            - `country: optional string or null`

                              The two letter [ISO country code](https://en.wikipedia.org/wiki/ISO_3166-1_alpha-2) of the user.

                              minLength: 2, maxLength: 2

                            - `region: optional string or null`

                              The region of the user.

                              minLength: 1, maxLength: 255

                            - `timezone: optional string or null`

                              The [IANA timezone](https://nodatime.org/TimeZones) of the user.

                              minLength: 1, maxLength: 255

                        - `BetaWebFetchTool20250910 object`

                          - `type: "web_fetch_20250910"`

                          - `name: "web_fetch"`

                            Name of the tool.

                            This is how the tool will be called by the model and in `tool_use` blocks.

                          - `allowed_callers: optional array of "direct" or "code_execution_20250825" or "code_execution_20260120" or "code_execution_20260521"`

                            - `"direct"`

                            - `"code_execution_20250825"`

                            - `"code_execution_20260120"`

                            - `"code_execution_20260521"`

                          - `allowed_domains: optional array of string or null`

                            List of domains to allow fetching from

                          - `blocked_domains: optional array of string or null`

                            List of domains to block fetching from

                          - `cache_control: optional BetaCacheControlEphemeral or null`

                            Create a cache control breakpoint at this content block.

                          - `citations: optional BetaCitationsConfigParam or null`

                            Citations configuration for fetched documents. Citations are disabled by default.

                          - `defer_loading: optional boolean`

                            If true, tool will not be included in initial system prompt. Only loaded when returned via tool_reference from tool search.

                          - `max_content_tokens: optional number or null`

                            Maximum number of tokens used by including web page text content in the context. The limit is approximate and does not apply to binary content such as PDFs.

                            minimum: 1

                          - `max_uses: optional number or null`

                            Maximum number of times the tool can be used in the API request.

                            minimum: 1

                          - `strict: optional boolean`

                            When true, guarantees schema validation on tool names and inputs

                          - `url_sources: optional BetaWebFetchURLSources or null`

                            Which sources contribute to the set of URLs the tool may fetch. Omitted means every source.

                            - `client_tool_results: optional BetaWebFetchURLSourceAll or BetaWebFetchURLSourceNone or BetaWebFetchURLSourceOnly or BetaWebFetchURLSourceExcept`

                              Which client tools' results contribute fetchable URLs: "all", "none", or an only or except list of client tool names from tools[].

                              - `BetaWebFetchURLSourceAll object`

                                The `url_sources` variant under which a source contributes in
                                full: every result of the tool filter's source, or all user input.

                                - `type: "all"`

                              - `BetaWebFetchURLSourceNone object`

                                The `url_sources` variant under which a source contributes nothing:
                                no result of the tool filter's source, or no user input.

                                - `type: "none"`

                              - `BetaWebFetchURLSourceOnly object`

                                The tool filter variant under which only the named tools' results
                                contribute.

                                - `type: "only"`

                                - `tools: array of BetaWebFetchURLSourceToolReference`

                                  - `type: "tool_reference"`

                                  - `name: string`

                              - `BetaWebFetchURLSourceExcept object`

                                The tool filter variant under which every result but the named
                                tools' contributes.

                                - `type: "except"`

                                - `tools: array of BetaWebFetchURLSourceToolReference`

                                  - `type: "tool_reference"`

                                  - `name: string`

                            - `server_tool_results: optional BetaWebFetchURLSourceAll or BetaWebFetchURLSourceNone or BetaWebFetchURLSourceOnly or BetaWebFetchURLSourceExcept`

                              Which server tools' results contribute fetchable URLs: "all", "none", or an only or except list of server tool names from tools[]; only web_search and web_fetch results ever contribute.

                              - `BetaWebFetchURLSourceAll object`

                                The `url_sources` variant under which a source contributes in
                                full: every result of the tool filter's source, or all user input.

                              - `BetaWebFetchURLSourceNone object`

                                The `url_sources` variant under which a source contributes nothing:
                                no result of the tool filter's source, or no user input.

                              - `BetaWebFetchURLSourceOnly object`

                                The tool filter variant under which only the named tools' results
                                contribute.

                              - `BetaWebFetchURLSourceExcept object`

                                The tool filter variant under which every result but the named
                                tools' contributes.

                            - `user_input: optional BetaWebFetchURLSourceAll or BetaWebFetchURLSourceNone`

                              Whether URLs in user messages are fetchable: "all" or "none".

                              - `BetaWebFetchURLSourceAll object`

                                The `url_sources` variant under which a source contributes in
                                full: every result of the tool filter's source, or all user input.

                              - `BetaWebFetchURLSourceNone object`

                                The `url_sources` variant under which a source contributes nothing:
                                no result of the tool filter's source, or no user input.

                        - `BetaWebSearchTool20260209 object`

                          - `type: "web_search_20260209"`

                          - `name: "web_search"`

                            Name of the tool.

                            This is how the tool will be called by the model and in `tool_use` blocks.

                          - `allowed_callers: optional array of "direct" or "code_execution_20250825" or "code_execution_20260120" or "code_execution_20260521"`

                            - `"direct"`

                            - `"code_execution_20250825"`

                            - `"code_execution_20260120"`

                            - `"code_execution_20260521"`

                          - `allowed_domains: optional array of string or null`

                            If provided, only these domains will be included in results. Cannot be used alongside `blocked_domains`.

                          - `blocked_domains: optional array of string or null`

                            If provided, these domains will never appear in results. Cannot be used alongside `allowed_domains`.

                          - `cache_control: optional BetaCacheControlEphemeral or null`

                            Create a cache control breakpoint at this content block.

                          - `defer_loading: optional boolean`

                            If true, tool will not be included in initial system prompt. Only loaded when returned via tool_reference from tool search.

                          - `max_uses: optional number or null`

                            Maximum number of times the tool can be used in the API request.

                            minimum: 1

                          - `strict: optional boolean`

                            When true, guarantees schema validation on tool names and inputs

                          - `user_location: optional BetaUserLocation or null`

                            Parameters for the user's location. Used to provide more relevant search results.

                        - `BetaWebFetchTool20260209 object`

                          - `type: "web_fetch_20260209"`

                          - `name: "web_fetch"`

                            Name of the tool.

                            This is how the tool will be called by the model and in `tool_use` blocks.

                          - `allowed_callers: optional array of "direct" or "code_execution_20250825" or "code_execution_20260120" or "code_execution_20260521"`

                            - `"direct"`

                            - `"code_execution_20250825"`

                            - `"code_execution_20260120"`

                            - `"code_execution_20260521"`

                          - `allowed_domains: optional array of string or null`

                            List of domains to allow fetching from

                          - `blocked_domains: optional array of string or null`

                            List of domains to block fetching from

                          - `cache_control: optional BetaCacheControlEphemeral or null`

                            Create a cache control breakpoint at this content block.

                          - `citations: optional BetaCitationsConfigParam or null`

                            Citations configuration for fetched documents. Citations are disabled by default.

                          - `defer_loading: optional boolean`

                            If true, tool will not be included in initial system prompt. Only loaded when returned via tool_reference from tool search.

                          - `max_content_tokens: optional number or null`

                            Maximum number of tokens used by including web page text content in the context. The limit is approximate and does not apply to binary content such as PDFs.

                            minimum: 1

                          - `max_uses: optional number or null`

                            Maximum number of times the tool can be used in the API request.

                            minimum: 1

                          - `strict: optional boolean`

                            When true, guarantees schema validation on tool names and inputs

                          - `url_sources: optional BetaWebFetchURLSources or null`

                            Which sources contribute to the set of URLs the tool may fetch. Omitted means every source.

                        - `BetaWebFetchTool20260309 object`

                          Web fetch tool with use_cache parameter for bypassing cached content.

                          - `type: "web_fetch_20260309"`

                          - `name: "web_fetch"`

                            Name of the tool.

                            This is how the tool will be called by the model and in `tool_use` blocks.

                          - `allowed_callers: optional array of "direct" or "code_execution_20250825" or "code_execution_20260120" or "code_execution_20260521"`

                            - `"direct"`

                            - `"code_execution_20250825"`

                            - `"code_execution_20260120"`

                            - `"code_execution_20260521"`

                          - `allowed_domains: optional array of string or null`

                            List of domains to allow fetching from

                          - `blocked_domains: optional array of string or null`

                            List of domains to block fetching from

                          - `cache_control: optional BetaCacheControlEphemeral or null`

                            Create a cache control breakpoint at this content block.

                          - `citations: optional BetaCitationsConfigParam or null`

                            Citations configuration for fetched documents. Citations are disabled by default.

                          - `defer_loading: optional boolean`

                            If true, tool will not be included in initial system prompt. Only loaded when returned via tool_reference from tool search.

                          - `max_content_tokens: optional number or null`

                            Maximum number of tokens used by including web page text content in the context. The limit is approximate and does not apply to binary content such as PDFs.

                            minimum: 1

                          - `max_uses: optional number or null`

                            Maximum number of times the tool can be used in the API request.

                            minimum: 1

                          - `strict: optional boolean`

                            When true, guarantees schema validation on tool names and inputs

                          - `url_sources: optional BetaWebFetchURLSources or null`

                            Which sources contribute to the set of URLs the tool may fetch. Omitted means every source.

                          - `use_cache: optional boolean`

                            Whether to use cached content. Set to false to bypass the cache and fetch fresh content. Only set to false when the user explicitly requests fresh content or when fetching rapidly-changing sources.

                        - `BetaWebSearchTool20260318 object`

                          - `type: "web_search_20260318"`

                          - `name: "web_search"`

                            Name of the tool.

                            This is how the tool will be called by the model and in `tool_use` blocks.

                          - `allowed_callers: optional array of "direct" or "code_execution_20250825" or "code_execution_20260120" or "code_execution_20260521"`

                            - `"direct"`

                            - `"code_execution_20250825"`

                            - `"code_execution_20260120"`

                            - `"code_execution_20260521"`

                          - `allowed_domains: optional array of string or null`

                            If provided, only these domains will be included in results. Cannot be used alongside `blocked_domains`.

                          - `blocked_domains: optional array of string or null`

                            If provided, these domains will never appear in results. Cannot be used alongside `allowed_domains`.

                          - `cache_control: optional BetaCacheControlEphemeral or null`

                            Create a cache control breakpoint at this content block.

                          - `defer_loading: optional boolean`

                            If true, tool will not be included in initial system prompt. Only loaded when returned via tool_reference from tool search.

                          - `max_uses: optional number or null`

                            Maximum number of times the tool can be used in the API request.

                            minimum: 1

                          - `response_inclusion: optional "full" or "excluded"`

                            How this tool's result blocks appear in the API response when the result was consumed by a completed code_execution call in the same turn. 'full' returns the complete content (default). 'excluded' drops the nested server_tool_use and result block pair entirely. Results from direct calls, or from code_execution calls that paused before completing, are always returned in full so they can be sent back on the next turn.

                            - `"full"`

                            - `"excluded"`

                          - `strict: optional boolean`

                            When true, guarantees schema validation on tool names and inputs

                          - `user_location: optional BetaUserLocation or null`

                            Parameters for the user's location. Used to provide more relevant search results.

                        - `BetaWebFetchTool20260318 object`

                          - `type: "web_fetch_20260318"`

                          - `name: "web_fetch"`

                            Name of the tool.

                            This is how the tool will be called by the model and in `tool_use` blocks.

                          - `allowed_callers: optional array of "direct" or "code_execution_20250825" or "code_execution_20260120" or "code_execution_20260521"`

                            - `"direct"`

                            - `"code_execution_20250825"`

                            - `"code_execution_20260120"`

                            - `"code_execution_20260521"`

                          - `allowed_domains: optional array of string or null`

                            List of domains to allow fetching from

                          - `blocked_domains: optional array of string or null`

                            List of domains to block fetching from

                          - `cache_control: optional BetaCacheControlEphemeral or null`

                            Create a cache control breakpoint at this content block.

                          - `citations: optional BetaCitationsConfigParam or null`

                            Citations configuration for fetched documents. Citations are disabled by default.

                          - `defer_loading: optional boolean`

                            If true, tool will not be included in initial system prompt. Only loaded when returned via tool_reference from tool search.

                          - `max_content_tokens: optional number or null`

                            Maximum number of tokens used by including web page text content in the context. The limit is approximate and does not apply to binary content such as PDFs.

                            minimum: 1

                          - `max_uses: optional number or null`

                            Maximum number of times the tool can be used in the API request.

                            minimum: 1

                          - `response_inclusion: optional "full" or "excluded"`

                            How this tool's result blocks appear in the API response when the result was consumed by a completed code_execution call in the same turn. 'full' returns the complete content (default). 'excluded' drops the nested server_tool_use and result block pair entirely. Results from direct calls, or from code_execution calls that paused before completing, are always returned in full so they can be sent back on the next turn.

                            - `"full"`

                            - `"excluded"`

                          - `strict: optional boolean`

                            When true, guarantees schema validation on tool names and inputs

                          - `url_sources: optional BetaWebFetchURLSources or null`

                            Which sources contribute to the set of URLs the tool may fetch. Omitted means every source.

                          - `use_cache: optional boolean`

                            Whether to use cached content. Set to false to bypass the cache and fetch fresh content. Only set to false when the user explicitly requests fresh content or when fetching rapidly-changing sources.

                        - `BetaAdvisorTool20260301 object`

                          - `type: "advisor_20260301"`

                          - `model: Model`

                            The model that will complete your prompt.

                            See [models](https://docs.anthropic.com/en/docs/models-overview) for additional details and options.

                            - `"claude-opus-5-6"`

                              Powerful intelligence for coding, knowledge work, and long-running agents

                            - `"claude-sonnet-5-6"`

                              Efficient model for coding and agents

                            - `"claude-fable-5-2"`

                              Built for the most ambitious work in coding, enterprise workflows, and the sciences

                            - `"claude-mythos-5-2"`

                              Built for the most demanding cybersecurity and life sciences research, available through verification programs

                            - `"claude-haiku-5-5"`

                              Fastest model for high-volume, real-time tasks

                            - `"claude-sonnet-5-5"`

                              Efficient model for coding and agents

                            - `"claude-fable-5-1"`

                              Frontier intelligence for ambitious tasks across coding, scientific discovery, and enterprise workflows

                            - `"claude-opus-5-5"`

                              Powerful intelligence for coding, knowledge work, and long-running agents

                            - `"claude-mythos-5-1"`

                              Our most capable model for cybersecurity and biology research, available through trusted access programs

                            - `"claude-sonnet-5"`

                              Efficient model for coding and agents

                            - `"claude-fable-5"`

                              Next generation of intelligence for the hardest knowledge work and coding problems

                            - `"claude-mythos-5"`

                              Most capable model for cybersecurity and biology research

                            - `"claude-opus-5"`

                              Powerful intelligence for long-running agents and coding

                            - `"claude-opus-4-8"`

                              Powerful intelligence for long-running agents and coding

                            - `"claude-opus-4-7"`

                              Powerful intelligence for long-running agents and coding

                            - `"claude-opus-4-6"`

                              Powerful intelligence for long-running agents and coding

                            - `"claude-sonnet-4-6"`

                              Best combination of speed and intelligence

                            - `"claude-haiku-4-5"`

                            - `"claude-haiku-4-5-20251001"`

                            - `"claude-opus-4-5"`

                              **Deprecated**: Will reach end-of-life on January 22, 2027. Please migrate to claude-opus-5-5. Visit https://docs.anthropic.com/en/docs/resources/model-deprecations for more information.

                              Powerful intelligence for long-running agents and coding

                            - `"claude-opus-4-5-20251101"`

                              **Deprecated**: Will reach end-of-life on January 22, 2027. Please migrate to claude-opus-5-5. Visit https://docs.anthropic.com/en/docs/resources/model-deprecations for more information.

                              Powerful intelligence for long-running agents and coding

                            - `string`

                          - `name: "advisor"`

                            Name of the tool.

                            This is how the tool will be called by the model and in `tool_use` blocks.

                          - `allowed_callers: optional array of "direct" or "code_execution_20250825" or "code_execution_20260120" or "code_execution_20260521"`

                            - `"direct"`

                            - `"code_execution_20250825"`

                            - `"code_execution_20260120"`

                            - `"code_execution_20260521"`

                          - `cache_control: optional BetaCacheControlEphemeral or null`

                            Create a cache control breakpoint at this content block.

                          - `caching: optional BetaCacheControlEphemeral or null`

                            Caching for the advisor's own prompt. When set, each advisor call writes a cache entry at the given TTL so subsequent calls in the same conversation read the stable prefix. When omitted, the advisor prompt is not cached.

                          - `defer_loading: optional boolean`

                            If true, tool will not be included in initial system prompt. Only loaded when returned via tool_reference from tool search.

                          - `max_tokens: optional number or null`

                            Bounds the advisor's total output (thinking + text) per call. When the advisor hits this cap, the returned advisor_result or advisor_redacted_result block carries stop_reason='max_tokens', and a truncation note is appended to the advice text the worker model sees (inside the encrypted blob in redacted mode). When set, the API also passes the advisor its remaining-token budget, so the advisor shapes its output toward the cap. When omitted, the advisor model's default output cap applies and the API doesn't pass a budget.

                            minimum: 1024

                          - `max_uses: optional number or null`

                            Maximum number of times the tool can be used in the API request.

                            minimum: 1

                          - `strict: optional boolean`

                            When true, guarantees schema validation on tool names and inputs

                        - `BetaToolSearchToolBM25_20251119 object`

                          - `type: "tool_search_tool_bm25_20251119" or "tool_search_tool_bm25"`

                            - `"tool_search_tool_bm25_20251119"`

                            - `"tool_search_tool_bm25"`

                          - `name: "tool_search_tool_bm25"`

                            Name of the tool.

                            This is how the tool will be called by the model and in `tool_use` blocks.

                          - `allowed_callers: optional array of "direct" or "code_execution_20250825" or "code_execution_20260120" or "code_execution_20260521"`

                            - `"direct"`

                            - `"code_execution_20250825"`

                            - `"code_execution_20260120"`

                            - `"code_execution_20260521"`

                          - `cache_control: optional BetaCacheControlEphemeral or null`

                            Create a cache control breakpoint at this content block.

                          - `defer_loading: optional boolean`

                            If true, tool will not be included in initial system prompt. Only loaded when returned via tool_reference from tool search.

                          - `strict: optional boolean`

                            When true, guarantees schema validation on tool names and inputs

                        - `BetaToolSearchToolRegex20251119 object`

                          - `type: "tool_search_tool_regex_20251119" or "tool_search_tool_regex"`

                            - `"tool_search_tool_regex_20251119"`

                            - `"tool_search_tool_regex"`

                          - `name: "tool_search_tool_regex"`

                            Name of the tool.

                            This is how the tool will be called by the model and in `tool_use` blocks.

                          - `allowed_callers: optional array of "direct" or "code_execution_20250825" or "code_execution_20260120" or "code_execution_20260521"`

                            - `"direct"`

                            - `"code_execution_20250825"`

                            - `"code_execution_20260120"`

                            - `"code_execution_20260521"`

                          - `cache_control: optional BetaCacheControlEphemeral or null`

                            Create a cache control breakpoint at this content block.

                          - `defer_loading: optional boolean`

                            If true, tool will not be included in initial system prompt. Only loaded when returned via tool_reference from tool search.

                          - `strict: optional boolean`

                            When true, guarantees schema validation on tool names and inputs

                        - `BetaMCPToolset object`

                          Configuration for a group of tools from an MCP server.

                          Allows configuring enabled status and defer_loading for all tools
                          from an MCP server, with optional per-tool overrides.

                          - `type: "mcp_toolset"`

                          - `mcp_server_name: string`

                            Name of the MCP server to configure tools for

                            minLength: 1, maxLength: 255

                          - `cache_control: optional BetaCacheControlEphemeral or null`

                            Create a cache control breakpoint at this content block.

                          - `configs: optional map[BetaMCPToolConfig] or null`

                            Configuration overrides for specific tools, keyed by tool name

                            - `defer_loading: optional boolean`

                            - `enabled: optional boolean`

                          - `default_config: optional BetaMCPToolDefaultConfig`

                            Default configuration applied to all tools from this server

                            - `defer_loading: optional boolean`

                            - `enabled: optional boolean`

                          - `tools: optional array of BetaMCPToolParam or null`

                            The server's tool listing, pinned: when present, the server is not asked for its tools before sampling and exactly these entries, with `default_config` and `configs` applied, are the toolset's tools. Copy it from the `mcp_tool_listing` block of an earlier response.

                            - `input_schema: map[unknown]`

                              The tool's input schema as the MCP server lists it, verbatim.

                            - `name: string`

                              The tool's name as the MCP server lists it (not prefixed with the server name).

                              minLength: 1

                            - `description: optional string or null`

                              The tool's description as the MCP server lists it.

                        - `BetaWaitTool20261101 object`

                          The tool that the model calls when it has nothing to do until a running
                          tool call has a result.

                          Declare it from the first request of a conversation, so that `tools` does not
                          change midway. A request must declare it once `messages` holds a `tool_result`
                          whose `status` is `running`, or a later result for the same call.

                          The API does not wait. After a `wait` call, send your next request when a
                          result is ready, or when any `timeout_seconds` in the `wait` call's input or
                          your `max_wait_seconds` has passed. In that request, answer the `wait` call
                          with a `tool_result` of its own, and send each ready result as a `tool_result`
                          with the `tool_use_id` of the call that it belongs to.

                          - `type: "wait_20261101"`

                          - `name: "wait"`

                            Name of the tool.

                            This is how the tool will be called by the model and in `tool_use` blocks.

                          - `cache_control: optional BetaCacheControlEphemeral or null`

                            Create a cache control breakpoint at this content block.

                          - `max_wait_seconds: optional number`

                            The longest that one wait may last, in seconds. The model is told this limit. The API does not enforce it, so your code must end the wait.

                            minimum: 1, maximum: 86400

                  - `cache_control: optional BetaCacheControlEphemeral or null`

                    Create a cache control breakpoint at this content block.

                - `BetaRequestToolRemovalBlock object`

                  Mid-conversation directive to withdraw a tool.

                  `tool` references a tool (or MCP toolset) by name: one declared in the
                  request's `tools` or defined earlier in `messages`. It is no longer
                  offered to the model from this point in the conversation onward.

                  - `type: "tool_removal"`

                  - `tool: BetaToolChangeToolReference or BetaToolChangeMCPToolReference or BetaToolChangeMCPToolsetReference`

                    - `BetaToolChangeToolReference object`

                      Reference to a single tool, by the name the model uses to call it: a
                      tool declared in `tools` or defined by an earlier `tool_addition`
                      block. Does not accept the composed `{server}_{name}` form the server
                      assigns to MCP-resolved tools; use `mcp_tool_reference` or
                      `mcp_toolset_reference` for those.

                    - `BetaToolChangeMCPToolReference object`

                      Reference to a single MCP tool by its server and remote name; the
                      same `server_name`/`name` pair `mcp_tool_use` carries.

                    - `BetaToolChangeMCPToolsetReference object`

                      Reference to every tool in the named MCP server's toolset.

                  - `cache_control: optional BetaCacheControlEphemeral or null`

                    Create a cache control breakpoint at this content block.

            - `BetaRequestToolAdditionBlock object`

              Mid-conversation directive to make a tool available.

              `tool` is a reference to a tool (or MCP toolset) declared in the
              request's `tools`. Under the `inline-tools-2026-09-15` beta it may
              instead be a reference to a tool defined earlier in `messages`, or a
              `tool_definition` object that carries an inline tool definition in
              `definition` (the same object a `tools` entry holds). An `mcp_toolset`
              definition also requires `mcp-client-2026-09-15` or a later MCP beta. The tool is
              offered to the model from this point in the conversation onward.

            - `BetaRequestToolRemovalBlock object`

              Mid-conversation directive to withdraw a tool.

              `tool` references a tool (or MCP toolset) by name: one declared in the
              request's `tools` or defined earlier in `messages`. It is no longer
              offered to the model from this point in the conversation onward.

            - `BetaMCPToolListingBlockParam object`

              The tool listing an MCP server returned while an earlier response was
              produced, as that response carried it. Send the assistant message back
              unchanged, this block included, and the server uses this listing for the
              matching `mcp_toolset` instead of asking the MCP server again.

              - `type: "mcp_tool_listing"`

              - `mcp_server_name: string`

                The name of the MCP server this listing came from, as `mcp_servers` declares it.

                minLength: 1, maxLength: 255

              - `tools: array of BetaMCPToolParam`

                The server's tools, exactly as the response listed them.

                - `input_schema: map[unknown]`

                  The tool's input schema as the MCP server lists it, verbatim.

                - `name: string`

                  The tool's name as the MCP server lists it (not prefixed with the server name).

                  minLength: 1

                - `description: optional string or null`

                  The tool's description as the MCP server lists it.

            - `BetaFallbackBlockParam object`

              A `fallback` block echoed back from a prior response.

              Accepted in `messages[].content` and not rendered into the prompt; not
              validated against the request's `fallbacks` chain or top-level `model`.

              When you send the assistant turn back, keep this block in its
              original position. The block marks the boundary between content produced
              before and after a fallback hop, and the server relies on that boundary
              to validate the turn: when thinking runs flank the boundary, omitting
              the block merges them into one span the server cannot validate (the
              request is rejected), and moving it into the middle of a single run is
              likewise rejected; between non-thinking blocks the block's placement has
              no effect on thinking validation.

              Some blocks from before the turn's final `fallback` block must be left
              out when you send the turn back, and no `tool_result` is sent for a
              `tool_use` block you left out.

              See the [refusals and fallback guide](https://platform.claude.com/docs/en/build-with-claude/refusals-and-fallback?sdk=http#continuing-the-conversation) to learn which blocks to keep.

              - `type: "fallback"`

              - `from: BetaFallbackInfoParam`

                Identifies one hop of a fallback transition.

                - `model: Model`

                  The model that will complete your prompt.

                  See [models](https://docs.anthropic.com/en/docs/models-overview) for additional details and options.

              - `to: BetaFallbackInfoParam`

                Identifies one hop of a fallback transition.

              - `trigger: optional unknown`

                The response block's `trigger`, echoed verbatim. Accepted and ignored by the server; any object or `null` is allowed.

        - `role: "user"`

      - `BetaAssistantMessageParam object`

        - `content: BetaMessageContentParam`

        - `role: "assistant"`

      - `BetaSystemMessageParam object`

        - `role: "system"`

        - `clear_at: optional "next_user_message" or "never" or null`

          How long this system message's text stays in front of the model. `"never"` (the default) renders it on every request that includes it. `"next_user_message"` renders it only for the user turn it follows: once a later `role: "user"` message exists in `messages` the message stays in the array (send it unchanged) but is no longer shown to the model. Only permitted on `role: "system"` messages.

          - `"next_user_message"`

          - `"never"`

        - `content: optional string or array of BetaTextBlockParam or BetaRequestToolAdditionBlock or BetaRequestToolRemovalBlock`

          - `string`

          - `Blocks = array of BetaTextBlockParam or BetaRequestToolAdditionBlock or BetaRequestToolRemovalBlock`

            - `BetaTextBlockParam object`

            - `BetaRequestToolAdditionBlock object`

              Mid-conversation directive to make a tool available.

              `tool` is a reference to a tool (or MCP toolset) declared in the
              request's `tools`. Under the `inline-tools-2026-09-15` beta it may
              instead be a reference to a tool defined earlier in `messages`, or a
              `tool_definition` object that carries an inline tool definition in
              `definition` (the same object a `tools` entry holds). An `mcp_toolset`
              definition also requires `mcp-client-2026-09-15` or a later MCP beta. The tool is
              offered to the model from this point in the conversation onward.

            - `BetaRequestToolRemovalBlock object`

              Mid-conversation directive to withdraw a tool.

              `tool` references a tool (or MCP toolset) by name: one declared in the
              request's `tools` or defined earlier in `messages`. It is no longer
              offered to the model from this point in the conversation onward.

        - `output_config: optional BetaSystemMessageOutputConfig or null`

          Per-message output configuration on a role:"system" input message.

          Fields here apply per-turn; `format` remains top-level only. An
          empty `{}` is accepted on a message that carries content; a message
          with neither content nor output_config fields is rejected.

          - `effort: optional "low" or "medium" or "high" or 2 more or null`

            How much effort the model should put into its response. Higher effort levels may result in more thorough analysis but take longer.

            Valid values are `low`, `medium`, `high`, `xhigh`, or `max`.

            - `"low"`

            - `"medium"`

            - `"high"`

            - `"xhigh"`

            - `"max"`

    - `model: Model`

      The model that will complete your prompt.

      See [models](https://docs.anthropic.com/en/docs/models-overview) for additional details and options.

    - `billing_policy: optional BetaBillingPolicy or null`

      Declares which organization is billed for this request. `{"type": "billing_policy", "bill_to": "user_profile"}` bills the customer behind the user profile named in the `anthropic-user-profile-id` header, instead of your organization. If that customer has not linked an Anthropic organization to the profile, or has not allowed your organization to bill it, the request is rejected rather than billed to you. Omit the field, or send `"bill_to": "self"` (the default), to be billed as usual.

      Message Batches does not currently support billing the customer behind a user profile. In a batch, omit the field or send `"bill_to": "self"`. A request in a batch that sets `"bill_to": "user_profile"` gets an `errored` result with an `invalid_request_error`, nobody is billed for it, and the batch's other requests run as usual.

      - `type: "billing_policy"`

      - `bill_to: optional BetaBillTo`

        Who is billed. `self`, the default, bills your organization, as if `billing_policy` were omitted. `user_profile` bills the customer behind the user profile the request names; if that customer has not linked an Anthropic organization to the profile, or has not allowed your organization to bill it, the request is rejected rather than billed to you.

        - `"self"`

        - `"user_profile"`

    - `cache_control: optional BetaCacheControlEphemeral or null`

      Top-level cache control automatically applies a cache_control marker to the last cacheable block in the request.

    - `compaction: optional BetaCompactionConfig or null`

      Compaction configuration.

      When set on `POST /v1/messages`, the request is a compaction request: the conversation in `messages` is summarized and the response holds only the resulting `compaction` block (`stop_reason` `"compaction"`), which later requests send first in `messages` in place of the messages it summarizes. `POST /v1/messages/count_tokens` accepts this parameter and ignores it: the count it returns is for the conversation in `messages` as sent. Cannot be combined with `context_management`.

      - `type: "summarize"`

      - `instructions: optional string or null`

        Replaces the server's default summarization prompt for this request. An empty or whitespace-only value counts as absent.

        maxLength: 16384

    - `container: optional BetaContainerParams or string or null`

      Container identifier for reuse across requests.

      - `BetaContainerParams object`

        Container parameters with skills to be loaded.

        - `id: optional string or null`

          Container id

        - `skills: optional array of BetaSkillParams or null`

          List of skills to load in the container

          maxItems: 20

          - `type: "anthropic" or "custom"`

            Type of skill - either 'anthropic' (built-in) or 'custom' (user-defined)

            - `"anthropic"`

            - `"custom"`

          - `skill_id: string`

            Skill ID

            minLength: 1, maxLength: 64

          - `version: optional string`

            Skill version or 'latest' for most recent version

            minLength: 1, maxLength: 64

      - `string`

    - `context_management: optional BetaContextManagementConfig or null`

      Context management configuration.

      This allows you to control how Claude manages context across multiple requests, such as whether to clear function results or not.

      - `edits: optional array of BetaClearToolUses20250919Edit or BetaClearThinking20251015Edit or BetaCompact20260112Edit`

        List of context management edits to apply

        - `BetaClearToolUses20250919Edit object`

          - `type: "clear_tool_uses_20250919"`

          - `clear_at_least: optional BetaInputTokensClearAtLeast or null`

            Minimum number of tokens that must be cleared when triggered. Context will only be modified if at least this many tokens can be removed.

            - `type: "input_tokens"`

            - `value: number`

              minimum: 0

          - `clear_tool_inputs: optional boolean or array of string or null`

            Whether to clear all tool inputs (bool) or specific tool inputs to clear (list)

            - `boolean`

            - `array of string`

          - `exclude_tools: optional array of string or null`

            Tool names whose uses are preserved from clearing

          - `keep: optional BetaToolUsesKeep`

            Number of tool uses to retain in the conversation

            - `type: "tool_uses"`

            - `value: number`

              minimum: 0

          - `trigger: optional BetaInputTokensTrigger or BetaToolUsesTrigger`

            Condition that triggers the context management strategy

            - `BetaInputTokensTrigger object`

              - `type: "input_tokens"`

              - `value: number`

                minimum: 1

            - `BetaToolUsesTrigger object`

              - `type: "tool_uses"`

              - `value: number`

                minimum: 1

        - `BetaClearThinking20251015Edit object`

          - `type: "clear_thinking_20251015"`

          - `keep: optional BetaThinkingTurns or BetaAllThinkingTurns or "all"`

            Number of most recent assistant turns to keep thinking blocks for. Older turns will have their thinking blocks removed.

            - `BetaThinkingTurns object`

              - `type: "thinking_turns"`

              - `value: number`

                minimum: 1

            - `BetaAllThinkingTurns object`

              - `type: "all"`

            - `"all"`

        - `BetaCompact20260112Edit object`

          Automatically compact older context when reaching the configured trigger threshold.

          - `type: "compact_20260112"`

          - `instructions: optional string or null`

            Additional instructions for summarization.

          - `pause_after_compaction: optional boolean`

            Whether to pause after compaction and return the compaction block to the user.

          - `trigger: optional BetaInputTokensTrigger or null`

            When to trigger compaction. Defaults to 150000 input tokens.

    - `diagnostics: optional BetaDiagnosticsParam or null`

      Request-level diagnostics. Supply `previous_message_id` to have the response include `diagnostics.cache_miss_reason` explaining any prompt-cache divergence from that prior request.

      - `previous_message_id: optional string or null`

        The `id` (`msg_...`) from this client's previous /v1/messages response. The server compares that request's prompt fingerprint against this one and returns `diagnostics.cache_miss_reason` when the prompt-cache prefix could not be reused. Pass `null` on the first turn to opt in without a prior message to compare.

        maxLength: 256

    - `fallback_credit_token: optional string or BetaFallbackCreditTokenParam or null`

      The `fallback_credit_token` from a prior refusal's `stop_details`.

      When a preceding request was refused and returned a `fallback_credit_token`,
      pass that code here on the retry to have the retry's cache-creation tokens
      for the prefix that was warm on the refused model billed at the cache-read
      rate. Must be redeemed by the same organization and workspace, with the same
      request body (optionally extended by one appended `assistant` message whose
      content is the partial text — with any trailing whitespace stripped from
      the final text block — and paired server-tool blocks streamed before the
      refusal; the appended-assistant form is not available for requests with
      `output_format` set or forced `tool_choice`), on an eligible fallback
      model, on the same platform,
      and within 5 minutes of the refusal; a mismatch is a 400. A token minted
      mid-server-tool-loop whose partial content was continuable may only be
      redeemed with the appended-assistant form — if an exact-body retry is
      rejected with a 400 saying the token must be redeemed by continuing the
      partial response, retry with the appended-assistant form instead.

      When the appended-assistant form is used on a model that otherwise disallows
      assistant-turn prefill, this token also authorizes that one prefill.

      - `string`

      - `BetaFallbackCreditTokenParam object`

        Object form of `fallback_credit_token`: the token plus a redemption
        mode.

        Requires `anthropic-beta: fallback-credit-2026-07-01`; without that
        header the field accepts the bare string only. The bare string and the
        mode-less object are equivalent (both select `strict`), so wrapping
        an existing token changes nothing by itself.

        - `token: string`

          The opaque `fallback_credit_token` from a prior refusal's `stop_details` — the same string the bare-string form carries.

          minLength: 1, maxLength: 2048

        - `mode: optional "strict" or "best_effort"`

          How a failing token affects the retry. `strict` (the default, and the bare-string behavior): a failing redemption is a 400 and the retry is not served. `best_effort`: the retry is served either way — a token-layer failure no longer rejects the request; the retry proceeds at normal price and the outcome is reported on the response's `usage.fallback_credit`. Two failures stay hard in both modes: a malformed token, and combining `fallback_credit_token` with `fallbacks`.

          - `"strict"`

          - `"best_effort"`

    - `fallbacks: optional BetaFallbacksParam or null`

      Opt-in server-side retry on one or more substitute models when the requested model declines for policy reasons. Tried in order: if the first entry also declines, the second is tried, and so on. Some models don't support fallbacks; on those models, a list of fallback models returns a 400 error. See [Server-side fallback](https://platform.claude.com/docs/en/build-with-claude/refusals-and-fallback?sdk=http#server-side-fallback). The string "default" requests the requested model's server-defined default fallback configuration. On a model that doesn't support fallbacks, the request runs on the requested model alone, so a declined request stays declined.

      - `array of BetaFallbackParam`

        - `model: Model`

          The model that will complete your prompt.

          See [models](https://docs.anthropic.com/en/docs/models-overview) for additional details and options.

        - `max_tokens: optional number or null`

          The `max_tokens` for the fallback attempt that uses this `fallbacks` entry's `model`, in place of the request's `max_tokens`. If you leave it out or set it to `null`, the attempt uses the request's `max_tokens`.

          See the [refusals and fallback guide](https://platform.claude.com/docs/en/build-with-claude/refusals-and-fallback?sdk=http#naming-your-own-fallback-models) to learn more about fallback entries.

        - `output_config: optional BetaOutputConfig or null`

          Output parameters for the fallback attempt that uses this `fallbacks` entry's `model`, combined with the request's `output_config` one field at a time.

          - `format`: If you leave it out, the attempt uses the request's `format`. If you set it to `null`, the attempt runs without a format.
          - `effort`: If you leave it out, the attempt uses the request's `effort` when `model` supports that level with the attempt's `thinking`. If the request doesn't set `effort`, if `model` doesn't support the level, or if you set `effort` to `null`, the attempt runs at the default effort of `model`.
          - `task_budget`: If you leave it out, the attempt uses the request's `task_budget` when `model` accepts a task budget of that size. If the request doesn't set `task_budget`, if `model` doesn't accept it, or if you set `task_budget` to `null`, the attempt runs without a task budget.

          Set `output_config` to `null` to run the attempt without a format or a task budget, at the default effort of `model`.

          These rules apply with the `server-side-fallback-2026-07-01` beta header.

          - `effort: optional "low" or "medium" or "high" or 2 more or null`

            How much effort the model should put into its response. Higher effort levels may result in more thorough analysis but take longer.

            Valid values are `low`, `medium`, `high`, `xhigh`, or `max`.

            - `"low"`

            - `"medium"`

            - `"high"`

            - `"xhigh"`

            - `"max"`

          - `format: optional BetaJSONOutputFormat or null`

            A schema to specify Claude's output format in responses. See [structured outputs](https://platform.claude.com/docs/en/build-with-claude/structured-outputs?sdk=http)

            - `type: "json_schema"`

            - `schema: map[unknown]`

              The JSON schema of the format

          - `task_budget: optional BetaTokenTaskBudget or null`

            Configuration for token budget tracking across contexts.

            - `type: "tokens"`

              The budget type. Currently only 'tokens' is supported.

            - `total: number`

              Total token budget across all contexts in the session.

              minimum: 1024

            - `remaining: optional number or null`

              Remaining tokens in the budget. Use this to track usage across contexts when implementing compaction client-side. Defaults to total if not provided.

              minimum: 0

        - `speed: optional "standard" or "fast" or null`

          The inference speed mode for the fallback attempt that uses this `fallbacks` entry's `model`. If you leave it out, the attempt runs at `fast` speed only when the request sets `speed` to `fast` and your organization can use fast mode on `model`.

          Otherwise, or when you set this field to `null`, the attempt runs at `standard` speed.

          These rules apply with the `server-side-fallback-2026-07-01` beta header.

          - `"standard"`

          - `"fast"`

        - `thinking: optional BetaThinkingConfigEnabled or BetaThinkingConfigDisabled or BetaThinkingConfigBetweenTools or BetaThinkingConfigAdaptive or null`

          The thinking configuration for the fallback attempt that uses this `fallbacks` entry's `model`. If you leave it out, the attempt uses the request's `thinking` when `model` supports that thinking `type`.

          If you leave it out and the request's thinking `type` is `between_tools` but `model` doesn't support `between_tools`, the attempt uses `disabled` if `model` supports it. Otherwise, if `model` doesn't support the request's thinking `type`, if the request doesn't set `thinking`, or if you set this field to `null`, the attempt uses the thinking `type` that `model` uses when a request leaves out `thinking`. The request's `thinking.display` still applies where `model` allows it.

          These rules apply with the `server-side-fallback-2026-07-01` beta header.

          - `BetaThinkingConfigEnabled object`

            - `type: "enabled"`

            - `budget_tokens: number`

              Determines how many tokens Claude can use for its internal reasoning process. Larger budgets can enable more thorough analysis for complex problems, improving response quality.

              Must be ≥1024 and less than `max_tokens`.

              See [extended thinking](https://platform.claude.com/docs/en/build-with-claude/extended-thinking?sdk=http) for details.

              minimum: 1024

            - `block_binding: optional BetaThinkingBlockBinding or null`

              Controls for block binding: what happens when a thinking block this request sends back fails the conversation check. `null`, absent or an empty object means every default.

              - `prefix_mismatch_behavior: optional BetaThinkingPrefixMismatchBehavior or null`

                "error" (default) | "drop_block". What happens when a thinking block in `messages` fails the conversation check (it was created in a different conversation, or the messages before it have changed since). "error" fails the request with a 400 error. "drop_block" removes the failing blocks and the request proceeds; each removal is reported in `input_transformations`.

                - `"error"`

                - `"drop_block"`

            - `display: optional "summarized" or "omitted" or "updates" or "titles" or null`

              Controls how thinking content appears in the response. When set to `summarized`, thinking is returned normally. When set to `omitted`, thinking content is redacted but a signature is returned for multi-turn continuity. The default depends on the model; see [Controlling thinking display](https://platform.claude.com/docs/en/build-with-claude/thinking?sdk=http#controlling-thinking-display).

              - `"summarized"`

              - `"omitted"`

              - `"updates"`

              - `"titles"`

          - `BetaThinkingConfigDisabled object`

            - `type: "disabled"`

          - `BetaThinkingConfigBetweenTools object`

            - `type: "between_tools"`

          - `BetaThinkingConfigAdaptive object`

            - `type: "adaptive"`

            - `block_binding: optional BetaThinkingBlockBinding or null`

              Controls for block binding: what happens when a thinking block this request sends back fails the conversation check. `null`, absent or an empty object means every default.

            - `display: optional "summarized" or "omitted" or "updates" or "titles" or null`

              Controls how thinking content appears in the response. When set to `summarized`, thinking is returned normally. When set to `omitted`, thinking content is redacted but a signature is returned for multi-turn continuity. The default depends on the model; see [Controlling thinking display](https://platform.claude.com/docs/en/build-with-claude/thinking?sdk=http#controlling-thinking-display).

              - `"summarized"`

              - `"omitted"`

              - `"updates"`

              - `"titles"`

      - `"default"`

    - `inference_geo: optional string or null`

      Specifies the geographic region for inference processing. If not specified, the workspace's `default_inference_geo` is used.

    - `mcp_servers: optional array of BetaRequestMCPServerURLDefinition`

      MCP servers to be utilized in this request

      maxItems: 20

      - `type: "url"`

      - `name: string`

      - `url: string`

      - `authorization_token: optional string or null`

      - `tool_configuration: optional BetaRequestMCPServerToolConfiguration or null`

        - `allowed_tools: optional array of string or null`

        - `enabled: optional boolean or null`

    - `metadata: optional BetaMetadata`

      An object describing metadata about the request.

      - `user_id: optional string or null`

        An external identifier for the user who is associated with the request.

        This should be a uuid, hash value, or other opaque identifier. Anthropic may use this id to help detect abuse. Do not include any identifying information such as name, email address, or phone number.

        maxLength: 512

    - `output_config: optional BetaOutputConfig`

      Configuration options for the model's output, such as the output format.

    - `resumption: optional BetaResumptionParam or null`

      With `{"type": "enabled"}`, a response that stops at `max_tokens`, the server timeout, `pause_turn` or a refusal leaves any incomplete block out of `content`, and `stop_details.resumption` says whether a token continues the turn. After a refusal, the token is for another model. `{"type": "disabled"}`, the default, returns no token.

      - `BetaResumptionEnabled object`

        Pause the turn at a limit.

        - `type: "enabled"`

        - `token: optional string or null`

          The token in `stop_details.resumption` of the response that this request continues.

      - `BetaResumptionDisabled object`

        End the response at a limit.

        - `type: "disabled"`

    - `server_timeout_minutes: optional number or null`

      How many minutes the server works on the request: an integer from 15 to 60. The default is 60. The value is an upper bound and is not precise. A request that is still running at the timeout ends in a `timeout_error`. With `resumption` enabled, it ends with `stop_reason: "server_timeout"` instead, unless it has no new output or the server cannot stop it cleanly. A client that enables `resumption` can set its own timeout to the same value.

      minimum: 15, maximum: 60

    - `service_tier: optional "auto" or "standard_only"`

      Determines whether to use priority capacity (if available) or standard capacity for this request.

      Anthropic offers different levels of service for your API requests. See [service-tiers](https://platform.claude.com/docs/en/api/service-tiers?sdk=http) for details.

      - `"auto"`

      - `"standard_only"`

    - `speed: optional "standard" or "fast" or null`

      The inference speed mode for this request. `"fast"` enables high output-tokens-per-second inference.

      Some models require the `fast-mode-2026-02-01` beta header when `speed` is `"fast"`. See [fast mode](https://platform.claude.com/docs/en/build-with-claude/fast-mode?sdk=http) for which models.

      - `"standard"`

      - `"fast"`

    - `stop_sequences: optional array of string`

      Custom text sequences that will cause the model to stop generating.

      Our models will normally stop when they have naturally completed their turn, which will result in a response `stop_reason` of `"end_turn"`.

      If you want the model to stop generating when it encounters custom strings of text, you can use the `stop_sequences` parameter. If the model encounters one of the custom sequences, the response `stop_reason` value will be `"stop_sequence"` and the response `stop_sequence` value will contain the matched stop sequence.

    - `stream: optional boolean`

      Whether to incrementally stream the response using server-sent events. When `true`, SDKs return a raw event stream.

      In the TypeScript, Python and Ruby SDKs, the recommended way to stream is `messages.stream()`. It sets `stream` for you and accumulates the events into the final message. See [Streaming with SDKs](https://platform.claude.com/docs/en/build-with-claude/streaming?sdk=http#streaming-with-sdks) for an example in each language.

    - `system: optional string or array of BetaTextBlockParam`

      System prompt.

      A system prompt is a way of providing context and instructions to Claude, such as specifying a particular goal or role. See our [guide to system prompts](https://platform.claude.com/docs/en/build-with-claude/prompt-engineering/claude-prompting-best-practices?sdk=http#give-claude-a-role).

      - `string`

      - `array of BetaTextBlockParam`

        - `type: "text"`

        - `text: string`

          minLength: 1

        - `cache_control: optional BetaCacheControlEphemeral or null`

          Create a cache control breakpoint at this content block.

        - `citations: optional array of BetaTextCitationParam or null`

    - `thinking: optional BetaThinkingConfigParam`

      Configuration for Claude's thinking.

      With `{"type": "adaptive"}`, Claude decides when and how much to think. With `{"type": "enabled"}` (manual extended thinking), you set a `budget_tokens` of at least 1,024. Thinking tokens count toward your `max_tokens` limit.

      Which `type` values are accepted, and what happens when you omit `thinking`, depend on the model. See [thinking](https://platform.claude.com/docs/en/build-with-claude/thinking?sdk=http#configuring-thinking) for each model's behavior.

      - `BetaThinkingConfigEnabled object`

      - `BetaThinkingConfigDisabled object`

      - `BetaThinkingConfigBetweenTools object`

      - `BetaThinkingConfigAdaptive object`

    - `thread: optional BetaMessageThreadParam or null`

      Server-held conversation state (a Thread). `{"type": "create"}` asks the server to hold this conversation's state under the response's `id`; `{"type": "continue", "previous_message_id": ...}` resumes from a previous response so only the new turn's messages are sent. The response shape is unchanged.

      - `BetaThreadCreateParams object`

        Start holding conversation state under this response's `id`.

        - `type: "create"`

      - `BetaThreadContinueParams object`

        Resume from the response named by `previous_message_id`.

        - `type: "continue"`

        - `previous_message_id: string`

          The `id` of the previous response in this Thread.

    - `tool_choice: optional BetaToolChoice`

      How the model should use the provided tools. The model can use a specific tool, any available tool, decide by itself, or not use tools at all.

      - `BetaToolChoiceAuto object`

        The model will automatically decide whether to use tools.

        - `type: "auto"`

        - `disable_parallel_tool_use: optional boolean`

          Whether to disable parallel tool use.

          Defaults to `false`. If set to `true`, the model will output at most one tool use.

      - `BetaToolChoiceAny object`

        The model will use any available tools.

        - `type: "any"`

        - `disable_parallel_tool_use: optional boolean`

          Whether to disable parallel tool use.

          Defaults to `false`. If set to `true`, the model will output exactly one tool use.

      - `BetaToolChoiceTool object`

        The model will use the specified tool with `tool_choice.name`.

        - `type: "tool"`

        - `name: string`

          The name of the tool to use.

        - `disable_parallel_tool_use: optional boolean`

          Whether to disable parallel tool use.

          Defaults to `false`. If set to `true`, the model will output exactly one tool use.

      - `BetaToolChoiceNone object`

        The model will not be allowed to use tools.

        - `type: "none"`

    - `tools: optional array of BetaToolUnion`

      Definitions of tools that the model may use.

      If you include `tools` in your API request, the model may return `tool_use` content blocks that represent the model's use of those tools. You can then run those tools using the tool input generated by the model and then optionally return results back to the model using `tool_result` content blocks.

      There are two types of tools: **client tools** and **server tools**. The behavior described below applies to client tools. For [server tools](https://platform.claude.com/docs/en/agents-and-tools/tool-use/server-tools?sdk=http), see their individual documentation as each has its own behavior (e.g., the [web search tool](https://platform.claude.com/docs/en/agents-and-tools/tool-use/web-search-tool?sdk=http)).

      Each tool definition includes:

      * `name`: Name of the tool.
      * `description`: Optional, but strongly-recommended description of the tool.
      * `input_schema`: [JSON schema](https://json-schema.org/draft/2020-12) for the tool `input` shape that the model will produce in `tool_use` output content blocks.

      For example, if you defined `tools` as:

      ```json
      [
        {
          "name": "get_stock_price",
          "description": "Get the current stock price for a given ticker symbol.",
          "input_schema": {
            "type": "object",
            "properties": {
              "ticker": {
                "type": "string",
                "description": "The stock ticker symbol, e.g. AAPL for Apple Inc."
              }
            },
            "required": ["ticker"]
          }
        }
      ]
      ```

      And then asked the model "What's the S&P 500 at today?", the model might produce `tool_use` content blocks in the response like this:

      ```json
      [
        {
          "type": "tool_use",
          "id": "toolu_01D7FLrfh4GYq7yT1ULFeyMV",
          "name": "get_stock_price",
          "input": { "ticker": "^GSPC" }
        }
      ]
      ```

      You might then run your `get_stock_price` tool with `{"ticker": "^GSPC"}` as an input, and return the following back to the model in a subsequent `user` message:

      ```json
      [
        {
          "type": "tool_result",
          "tool_use_id": "toolu_01D7FLrfh4GYq7yT1ULFeyMV",
          "content": "259.75 USD"
        }
      ]
      ```

      Tools can be used for workflows that include running client-side tools and functions, or more generally whenever you want the model to produce a particular JSON structure of output.

      See our [guide](https://platform.claude.com/docs/en/agents-and-tools/tool-use/overview?sdk=http) for more details.

      - `BetaTool object`

      - `BetaToolBash20241022 object`

      - `BetaToolBash20250124 object`

      - `BetaCodeExecutionTool20250522 object`

      - `BetaCodeExecutionTool20250825 object`

      - `BetaCodeExecutionTool20260120 object`

        A `tools` entry for the code execution tool, version `code_execution_20260120`. It adds REPL state persistence to version `code_execution_20250825`.

        REPL state persistence applies with programmatic tool calling. With it, the Python interpreter state, such as variable bindings, persists across requests that reuse the container.

        See the [code execution tool guide](https://platform.claude.com/docs/en/agents-and-tools/tool-use/code-execution-tool?sdk=http#tool-versions) to learn what each tool version adds.

      - `BetaCodeExecutionTool20260521 object`

        Code execution tool with REPL state persistence.

      - `BetaBrowserToolset20260801 object`

        The browser toolset: a single `tools[]` entry (carrying no
        `name`) that declares the browser tool family. The model is served
        the family's tool with any members disabled via `configs` removed
        from its schema.

      - `BetaToolComputerUse20241022 object`

      - `BetaMemoryTool20250818 object`

      - `BetaToolComputerUse20250124 object`

      - `BetaToolTextEditor20241022 object`

      - `BetaToolComputerUse20251124 object`

      - `BetaComputerToolset20260801 object`

        The computer toolset: a single `tools[]` entry (carrying no
        `name`) that declares the computer tool family. The model is
        served the family's tool with any members disabled via `configs`
        removed from its schema. Every member is enabled by default, zoom
        included. The single-tool options `display_number` and
        `enable_zoom` are not fields of a toolset entry — it carries only
        `type`, `configs`, and `cache_control`; zoom is controlled
        via `configs.zoom.enabled`.

      - `BetaToolTextEditor20250124 object`

      - `BetaToolTextEditor20250429 object`

      - `BetaToolTextEditor20250728 object`

      - `BetaWebSearchTool20250305 object`

      - `BetaWebFetchTool20250910 object`

      - `BetaWebSearchTool20260209 object`

      - `BetaWebFetchTool20260209 object`

      - `BetaWebFetchTool20260309 object`

        Web fetch tool with use_cache parameter for bypassing cached content.

      - `BetaWebSearchTool20260318 object`

      - `BetaWebFetchTool20260318 object`

      - `BetaAdvisorTool20260301 object`

      - `BetaToolSearchToolBM25_20251119 object`

      - `BetaToolSearchToolRegex20251119 object`

      - `BetaMCPToolset object`

        Configuration for a group of tools from an MCP server.

        Allows configuring enabled status and defer_loading for all tools
        from an MCP server, with optional per-tool overrides.

      - `BetaWaitTool20261101 object`

        The tool that the model calls when it has nothing to do until a running
        tool call has a result.

        Declare it from the first request of a conversation, so that `tools` does not
        change midway. A request must declare it once `messages` holds a `tool_result`
        whose `status` is `running`, or a later result for the same call.

        The API does not wait. After a `wait` call, send your next request when a
        result is ready, or when any `timeout_seconds` in the `wait` call's input or
        your `max_wait_seconds` has passed. In that request, answer the `wait` call
        with a `tool_result` of its own, and send each ready result as a `tool_result`
        with the `tool_use_id` of the call that it belongs to.

    - `output_format: optional BetaJSONOutputFormat or null`

      **Deprecated**: Use `output_config.format` instead. This parameter will be removed in a future release.

      A schema to specify Claude's output format in responses. `output_config.format` replaces this parameter. See [structured outputs](https://platform.claude.com/docs/en/build-with-claude/structured-outputs?sdk=http)

### Returns

- `BetaMessageBatch object`

  - `type: "message_batch"`

    Object type.

    For Message Batches, this is always `"message_batch"`.

    default: message_batch

  - `id: string`

    Unique object identifier.

    The format and length of IDs may change over time.

  - `archived_at: string or null`

    RFC 3339 datetime string representing the time at which the Message Batch was archived and its results became unavailable.

    format: date-time

  - `cancel_initiated_at: string or null`

    RFC 3339 datetime string representing the time at which cancellation was initiated for the Message Batch. Specified only if cancellation was initiated.

    format: date-time

  - `created_at: string`

    RFC 3339 datetime string representing the time at which the Message Batch was created.

    format: date-time

  - `ended_at: string or null`

    RFC 3339 datetime string representing the time at which processing for the Message Batch ended. Specified only once processing ends.

    Processing ends when every request in a Message Batch has either succeeded, errored, canceled, or expired.

    format: date-time

  - `expires_at: string`

    RFC 3339 datetime string representing the time at which the Message Batch will expire and end processing, which is 24 hours after creation.

    format: date-time

  - `processing_status: "in_progress" or "canceling" or "ended"`

    Processing status of the Message Batch.

    - `"in_progress"`

    - `"canceling"`

    - `"ended"`

  - `request_counts: BetaMessageBatchRequestCounts`

    Tallies requests within the Message Batch, categorized by their status.

    Requests start as `processing` and move to one of the other statuses only once processing of the entire batch ends. The sum of all values always matches the total number of requests in the batch.

    - `canceled: number`

      Number of requests in the Message Batch that have been canceled.

      This is zero until processing of the entire Message Batch has ended.

      default: 0

    - `errored: number`

      Number of requests in the Message Batch that encountered an error.

      This is zero until processing of the entire Message Batch has ended.

      default: 0

    - `expired: number`

      Number of requests in the Message Batch that have expired.

      This is zero until processing of the entire Message Batch has ended.

      default: 0

    - `processing: number`

      Number of requests in the Message Batch that are processing.

      default: 0

    - `succeeded: number`

      Number of requests in the Message Batch that have completed successfully.

      This is zero until processing of the entire Message Batch has ended.

      default: 0

  - `results_url: string or null`

    URL to a `.jsonl` file containing the results of the Message Batch requests. Specified only once processing ends.

    Results in the file are not guaranteed to be in the same order as requests. Use the `custom_id` field to match results to requests.

### Errors

Any method can also return the general [HTTP errors](https://platform.claude.com/docs/en/api/errors?sdk=http).

Each code below is the value of `error.details.error_code` in the response body.

- `claude_code_key_creator_not_member` (HTTP status 400)

  The API key belongs to the Claude Code workspace, and the user who created it is no longer a member of the organization or of that workspace.

- `cmek_key_disabled` (HTTP status 400)

  The workspace's customer-managed encryption key is disabled or revoked. Re-enable the key, then retry.

- `organization_on_hold` (HTTP status 400)

  Anthropic has disabled the organization for trust and safety reasons. An organization disabled for any other reason, such as billing, does not get this code. `appeal_url`, when present, is where the organization can appeal.

- `workspace_human_review_disabled` (HTTP status 400)

  The request's Workspace has Human Review turned off, and this operation is not available there. Use a Workspace with Human Review on.

- `linked_billing_required` (HTTP status 403)

  The organization can only send requests that are billed to a customer through Linked billing. This request doesn't bill a user profile, or it bills one that's linked to the organization itself. Set `billing_policy.bill_to` to `"user_profile"` and name the customer's user profile in the `anthropic-user-profile-id` header.

- `enforced_spend_limit_reached` (HTTP status 429)

  The organization has crossed the monthly API usage threshold of its API tier.

### Example

```bash
curl https://api.anthropic.com/v1/messages/batches \
    -H 'Content-Type: application/json' \
    -H 'anthropic-version: 2026-10-21' \
    -H "Authorization: Bearer $ANTHROPIC_API_KEY" \
    -d '{
          "requests": [
            {
              "custom_id": "my-custom-id-1",
              "params": {
                "max_tokens": 1024,
                "messages": [
                  {
                    "content": "Hello, world",
                    "role": "user"
                  }
                ],
                "model": "claude-opus-5-5"
              }
            }
          ]
        }'
```

#### Response (200)

```json
{
  "id": "msgbatch_013Zva2CMHLNnXjNJJKqJ2EF",
  "archived_at": "2024-08-20T18:37:24.100435Z",
  "cancel_initiated_at": "2024-08-20T18:37:24.100435Z",
  "created_at": "2024-08-20T18:37:24.100435Z",
  "ended_at": "2024-08-20T18:37:24.100435Z",
  "expires_at": "2024-08-20T18:37:24.100435Z",
  "processing_status": "in_progress",
  "request_counts": {
    "canceled": 10,
    "errored": 30,
    "expired": 10,
    "processing": 100,
    "succeeded": 50
  },
  "results_url": "https://api.anthropic.com/v1/messages/batches/msgbatch_013Zva2CMHLNnXjNJJKqJ2EF/results",
  "type": "message_batch"
}
```

### Example (Claude Platform on AWS)

```bash
curl https://aws-external-anthropic.$AWS_REGION.api.aws/v1/messages/batches \
    -H 'Content-Type: application/json' \
    -H 'anthropic-version: 2026-10-21' \
    --aws-sigv4 "aws:amz:$AWS_REGION:aws-external-anthropic" \
    --user "$AWS_ACCESS_KEY_ID:$AWS_SECRET_ACCESS_KEY" \
    -H "x-amz-security-token: $AWS_SESSION_TOKEN" \
    -H "anthropic-workspace-id: $ANTHROPIC_AWS_WORKSPACE_ID" \
    -d '{
          "requests": [
            {
              "custom_id": "my-custom-id-1",
              "params": {
                "max_tokens": 1024,
                "messages": [
                  {
                    "content": "Hello, world",
                    "role": "user"
                  }
                ],
                "model": "claude-opus-5-5"
              }
            }
          ]
        }'
```

### Example (Google Cloud, Anthropic managed)

```bash
curl https://claude.googleapis.com/v1/projects/$ANTHROPIC_GOOGLE_CLOUD_PROJECT/locations/global/workspaces/$ANTHROPIC_GOOGLE_CLOUD_WORKSPACE_ID/invoke/v1/messages/batches \
    -H 'Content-Type: application/json' \
    -H 'anthropic-version: 2026-10-21' \
    -H "Authorization: Bearer $(gcloud auth application-default print-access-token)" \
    -d '{
          "requests": [
            {
              "custom_id": "my-custom-id-1",
              "params": {
                "max_tokens": 1024,
                "messages": [
                  {
                    "content": "Hello, world",
                    "role": "user"
                  }
                ],
                "model": "claude-opus-5-5"
              }
            }
          ]
        }'
```

## Retrieve a Message Batch

**GET** `/v1/messages/batches/{message_batch_id}`

This endpoint is idempotent and can be used to poll for Message Batch completion. To access the results of a Message Batch, make a request to the `results_url` field in the response.

Learn more about the Message Batches API in our [user guide](https://platform.claude.com/docs/en/build-with-claude/batch-processing?sdk=http)

### Path parameters

- `message_batch_id: string`

  ID of the Message Batch.

### Headers

- `"anthropic-version": optional string`

  The version of the Claude API you want to use.

  Read more about versioning and our version history [here](https://platform.claude.com/docs/en/api/versioning?sdk=http).

- `"anthropic-beta": optional array of AnthropicBeta`

  Optional header to specify the beta version(s) you want to use.

  - `string`

  - `"computer-use-2024-10-22"`

  - `"computer-use-2025-01-24"`

  - `"output-128k-2025-02-19"`

  - `"mcp-client-2025-04-04"`

  - `"mcp-client-2025-11-20"`

  - `"dev-full-thinking-2025-05-14"`

  - `"interleaved-thinking-2025-05-14"`

  - `"code-execution-2025-05-22"`

  - `"context-1m-2025-08-07"`

  - `"context-management-2025-06-27"`

  - `"model-context-window-exceeded-2025-08-26"`

  - `"fast-mode-2026-02-01"`

  - `"output-300k-2026-03-24"`

  - `"user-profiles-2026-03-24"`

  - `"user-profiles-2026-08-18"`

  - `"user-profiles-2026-09-04"`

  - `"advisor-tool-2026-03-01"`

  - `"managed-agents-2026-04-01"`

  - `"dreaming-2026-04-21"`

  - `"thinking-token-count-2026-05-13"`

  - `"server-side-fallback-2026-06-01"`

  - `"server-side-fallback-2026-07-01"`

  - `"fallback-credit-2026-06-01"`

  - `"fallback-credit-2026-07-01"`

  - `"agent-memory-2026-07-22"`

  - `"mid-conversation-tool-changes-2026-07-01"`

  - `"compact-2026-01-12"`

  - `"computer-use-2025-11-24"`

  - `"mcp-tunnels-2026-06-22"`

  - `"structured-outputs-2025-11-13"`

  - `"task-budgets-2026-03-13"`

  - `"thinking-display-updates-2026-08-18"`

  - `"mid-conversation-output-config-2026-07-01"`

  - `"thinking-binding-controls-2026-08-01"`

  - `"mid-conversation-system-clear-at-2026-08-21"`

  - `"compact-2026-09-04"`

  - `"inline-tools-2026-09-15"`

  - `"mcp-client-2026-09-15"`

  - `"ce-plugins-2026-09-01"`

  - `"spend-limit-reads-2026-09-26"`

  - `"telemetry-destinations-2026-08-11"`

  - `"webhooks-2026-10-07"`

  - `"admin-user-sign-out-2026-10-08"`

  - `"message-threads-2026-08-12"`

  - `"analytics-usage-cost-2026-08-24"`

  - `"experimental-claude-tag-2026-10-21"`

  - `"admin-ip-allowlist-2026-10-22"`

  - `"ce-claude-code-managed-settings-2026-10-06"`

  - `"ce-connectors-2026-09-16"`

  - `"ce-project-tags-2026-10-09"`

  - `"efs-2026-10-01"`

  - `"google-managed-data-controls-2026-09-01"`

  - `"mcp-client-2026-11-21"`

  - `"platform-efs-attestation-2026-11-05"`

  - `"resumption-2026-10-08"`

  - `"thinking-display-titles-2026-12-01"`

  - `"user-profiles-billing-2026-10-01"`

- `"anthropic-workspace-id": optional string`

  Optional header to select the Workspace for this request. The value is a Workspace ID (for example, `wrkspc_011CZkZaBF1tNoB5wlCeusgy`).

  Only needed for credentials that can act on more than one Workspace. A credential that belongs to a specific Workspace may omit it; if sent, it must match that Workspace.

### Returns

- `BetaMessageBatch object`

  - `type: "message_batch"`

    Object type.

    For Message Batches, this is always `"message_batch"`.

    default: message_batch

  - `id: string`

    Unique object identifier.

    The format and length of IDs may change over time.

  - `archived_at: string or null`

    RFC 3339 datetime string representing the time at which the Message Batch was archived and its results became unavailable.

    format: date-time

  - `cancel_initiated_at: string or null`

    RFC 3339 datetime string representing the time at which cancellation was initiated for the Message Batch. Specified only if cancellation was initiated.

    format: date-time

  - `created_at: string`

    RFC 3339 datetime string representing the time at which the Message Batch was created.

    format: date-time

  - `ended_at: string or null`

    RFC 3339 datetime string representing the time at which processing for the Message Batch ended. Specified only once processing ends.

    Processing ends when every request in a Message Batch has either succeeded, errored, canceled, or expired.

    format: date-time

  - `expires_at: string`

    RFC 3339 datetime string representing the time at which the Message Batch will expire and end processing, which is 24 hours after creation.

    format: date-time

  - `processing_status: "in_progress" or "canceling" or "ended"`

    Processing status of the Message Batch.

    - `"in_progress"`

    - `"canceling"`

    - `"ended"`

  - `request_counts: BetaMessageBatchRequestCounts`

    Tallies requests within the Message Batch, categorized by their status.

    Requests start as `processing` and move to one of the other statuses only once processing of the entire batch ends. The sum of all values always matches the total number of requests in the batch.

    - `canceled: number`

      Number of requests in the Message Batch that have been canceled.

      This is zero until processing of the entire Message Batch has ended.

      default: 0

    - `errored: number`

      Number of requests in the Message Batch that encountered an error.

      This is zero until processing of the entire Message Batch has ended.

      default: 0

    - `expired: number`

      Number of requests in the Message Batch that have expired.

      This is zero until processing of the entire Message Batch has ended.

      default: 0

    - `processing: number`

      Number of requests in the Message Batch that are processing.

      default: 0

    - `succeeded: number`

      Number of requests in the Message Batch that have completed successfully.

      This is zero until processing of the entire Message Batch has ended.

      default: 0

  - `results_url: string or null`

    URL to a `.jsonl` file containing the results of the Message Batch requests. Specified only once processing ends.

    Results in the file are not guaranteed to be in the same order as requests. Use the `custom_id` field to match results to requests.

### Errors

Any method can also return the general [HTTP errors](https://platform.claude.com/docs/en/api/errors?sdk=http).

Each code below is the value of `error.details.error_code` in the response body.

- `claude_code_key_creator_not_member` (HTTP status 400)

  The API key belongs to the Claude Code workspace, and the user who created it is no longer a member of the organization or of that workspace.

- `organization_on_hold` (HTTP status 400)

  Anthropic has disabled the organization for trust and safety reasons. An organization disabled for any other reason, such as billing, does not get this code. `appeal_url`, when present, is where the organization can appeal.

### Example

```bash
curl https://api.anthropic.com/v1/messages/batches/$MESSAGE_BATCH_ID \
    -H 'anthropic-version: 2026-10-21' \
    -H "Authorization: Bearer $ANTHROPIC_API_KEY"
```

#### Response (200)

```json
{
  "id": "msgbatch_013Zva2CMHLNnXjNJJKqJ2EF",
  "archived_at": "2024-08-20T18:37:24.100435Z",
  "cancel_initiated_at": "2024-08-20T18:37:24.100435Z",
  "created_at": "2024-08-20T18:37:24.100435Z",
  "ended_at": "2024-08-20T18:37:24.100435Z",
  "expires_at": "2024-08-20T18:37:24.100435Z",
  "processing_status": "in_progress",
  "request_counts": {
    "canceled": 10,
    "errored": 30,
    "expired": 10,
    "processing": 100,
    "succeeded": 50
  },
  "results_url": "https://api.anthropic.com/v1/messages/batches/msgbatch_013Zva2CMHLNnXjNJJKqJ2EF/results",
  "type": "message_batch"
}
```

### Example (Claude Platform on AWS)

```bash
curl https://aws-external-anthropic.$AWS_REGION.api.aws/v1/messages/batches/$MESSAGE_BATCH_ID \
    -H 'anthropic-version: 2026-10-21' \
    --aws-sigv4 "aws:amz:$AWS_REGION:aws-external-anthropic" \
    --user "$AWS_ACCESS_KEY_ID:$AWS_SECRET_ACCESS_KEY" \
    -H "x-amz-security-token: $AWS_SESSION_TOKEN" \
    -H "anthropic-workspace-id: $ANTHROPIC_AWS_WORKSPACE_ID"
```

### Example (Google Cloud, Anthropic managed)

```bash
curl https://claude.googleapis.com/v1/projects/$ANTHROPIC_GOOGLE_CLOUD_PROJECT/locations/global/workspaces/$ANTHROPIC_GOOGLE_CLOUD_WORKSPACE_ID/invoke/v1/messages/batches/$MESSAGE_BATCH_ID \
    -H 'anthropic-version: 2026-10-21' \
    -H "Authorization: Bearer $(gcloud auth application-default print-access-token)"
```

## List Message Batches

**GET** `/v1/messages/batches`

List all Message Batches within a Workspace. Most recently created batches are returned first.

Learn more about the Message Batches API in our [user guide](https://platform.claude.com/docs/en/build-with-claude/batch-processing?sdk=http)

### Query parameters

- `after_id: optional string`

  ID of the object to use as a cursor for pagination. When provided, returns the page of results immediately after this object.

- `before_id: optional string`

  ID of the object to use as a cursor for pagination. When provided, returns the page of results immediately before this object.

- `limit: optional number`

  Number of items to return per page.

  Defaults to `20`. Ranges from `1` to `1000`.

  default: 20, minimum: 1, maximum: 1000

### Headers

- `"anthropic-version": optional string`

  The version of the Claude API you want to use.

  Read more about versioning and our version history [here](https://platform.claude.com/docs/en/api/versioning?sdk=http).

- `"anthropic-beta": optional array of AnthropicBeta`

  Optional header to specify the beta version(s) you want to use.

  - `string`

  - `"computer-use-2024-10-22"`

  - `"computer-use-2025-01-24"`

  - `"output-128k-2025-02-19"`

  - `"mcp-client-2025-04-04"`

  - `"mcp-client-2025-11-20"`

  - `"dev-full-thinking-2025-05-14"`

  - `"interleaved-thinking-2025-05-14"`

  - `"code-execution-2025-05-22"`

  - `"context-1m-2025-08-07"`

  - `"context-management-2025-06-27"`

  - `"model-context-window-exceeded-2025-08-26"`

  - `"fast-mode-2026-02-01"`

  - `"output-300k-2026-03-24"`

  - `"user-profiles-2026-03-24"`

  - `"user-profiles-2026-08-18"`

  - `"user-profiles-2026-09-04"`

  - `"advisor-tool-2026-03-01"`

  - `"managed-agents-2026-04-01"`

  - `"dreaming-2026-04-21"`

  - `"thinking-token-count-2026-05-13"`

  - `"server-side-fallback-2026-06-01"`

  - `"server-side-fallback-2026-07-01"`

  - `"fallback-credit-2026-06-01"`

  - `"fallback-credit-2026-07-01"`

  - `"agent-memory-2026-07-22"`

  - `"mid-conversation-tool-changes-2026-07-01"`

  - `"compact-2026-01-12"`

  - `"computer-use-2025-11-24"`

  - `"mcp-tunnels-2026-06-22"`

  - `"structured-outputs-2025-11-13"`

  - `"task-budgets-2026-03-13"`

  - `"thinking-display-updates-2026-08-18"`

  - `"mid-conversation-output-config-2026-07-01"`

  - `"thinking-binding-controls-2026-08-01"`

  - `"mid-conversation-system-clear-at-2026-08-21"`

  - `"compact-2026-09-04"`

  - `"inline-tools-2026-09-15"`

  - `"mcp-client-2026-09-15"`

  - `"ce-plugins-2026-09-01"`

  - `"spend-limit-reads-2026-09-26"`

  - `"telemetry-destinations-2026-08-11"`

  - `"webhooks-2026-10-07"`

  - `"admin-user-sign-out-2026-10-08"`

  - `"message-threads-2026-08-12"`

  - `"analytics-usage-cost-2026-08-24"`

  - `"experimental-claude-tag-2026-10-21"`

  - `"admin-ip-allowlist-2026-10-22"`

  - `"ce-claude-code-managed-settings-2026-10-06"`

  - `"ce-connectors-2026-09-16"`

  - `"ce-project-tags-2026-10-09"`

  - `"efs-2026-10-01"`

  - `"google-managed-data-controls-2026-09-01"`

  - `"mcp-client-2026-11-21"`

  - `"platform-efs-attestation-2026-11-05"`

  - `"resumption-2026-10-08"`

  - `"thinking-display-titles-2026-12-01"`

  - `"user-profiles-billing-2026-10-01"`

- `"anthropic-workspace-id": optional string`

  Optional header to select the Workspace for this request. The value is a Workspace ID (for example, `wrkspc_011CZkZaBF1tNoB5wlCeusgy`).

  Only needed for credentials that can act on more than one Workspace. A credential that belongs to a specific Workspace may omit it; if sent, it must match that Workspace.

### Returns

- `data: array of BetaMessageBatch`

  - `type: "message_batch"`

    Object type.

    For Message Batches, this is always `"message_batch"`.

    default: message_batch

  - `id: string`

    Unique object identifier.

    The format and length of IDs may change over time.

  - `archived_at: string or null`

    RFC 3339 datetime string representing the time at which the Message Batch was archived and its results became unavailable.

    format: date-time

  - `cancel_initiated_at: string or null`

    RFC 3339 datetime string representing the time at which cancellation was initiated for the Message Batch. Specified only if cancellation was initiated.

    format: date-time

  - `created_at: string`

    RFC 3339 datetime string representing the time at which the Message Batch was created.

    format: date-time

  - `ended_at: string or null`

    RFC 3339 datetime string representing the time at which processing for the Message Batch ended. Specified only once processing ends.

    Processing ends when every request in a Message Batch has either succeeded, errored, canceled, or expired.

    format: date-time

  - `expires_at: string`

    RFC 3339 datetime string representing the time at which the Message Batch will expire and end processing, which is 24 hours after creation.

    format: date-time

  - `processing_status: "in_progress" or "canceling" or "ended"`

    Processing status of the Message Batch.

    - `"in_progress"`

    - `"canceling"`

    - `"ended"`

  - `request_counts: BetaMessageBatchRequestCounts`

    Tallies requests within the Message Batch, categorized by their status.

    Requests start as `processing` and move to one of the other statuses only once processing of the entire batch ends. The sum of all values always matches the total number of requests in the batch.

    - `canceled: number`

      Number of requests in the Message Batch that have been canceled.

      This is zero until processing of the entire Message Batch has ended.

      default: 0

    - `errored: number`

      Number of requests in the Message Batch that encountered an error.

      This is zero until processing of the entire Message Batch has ended.

      default: 0

    - `expired: number`

      Number of requests in the Message Batch that have expired.

      This is zero until processing of the entire Message Batch has ended.

      default: 0

    - `processing: number`

      Number of requests in the Message Batch that are processing.

      default: 0

    - `succeeded: number`

      Number of requests in the Message Batch that have completed successfully.

      This is zero until processing of the entire Message Batch has ended.

      default: 0

  - `results_url: string or null`

    URL to a `.jsonl` file containing the results of the Message Batch requests. Specified only once processing ends.

    Results in the file are not guaranteed to be in the same order as requests. Use the `custom_id` field to match results to requests.

- `first_id: string or null`

  First ID in the `data` list. Can be used as the `before_id` for the previous page.

- `has_more: boolean`

  Indicates if there are more results in the requested page direction.

- `last_id: string or null`

  Last ID in the `data` list. Can be used as the `after_id` for the next page.

### Errors

Any method can also return the general [HTTP errors](https://platform.claude.com/docs/en/api/errors?sdk=http).

Each code below is the value of `error.details.error_code` in the response body.

- `claude_code_key_creator_not_member` (HTTP status 400)

  The API key belongs to the Claude Code workspace, and the user who created it is no longer a member of the organization or of that workspace.

- `organization_on_hold` (HTTP status 400)

  Anthropic has disabled the organization for trust and safety reasons. An organization disabled for any other reason, such as billing, does not get this code. `appeal_url`, when present, is where the organization can appeal.

### Example

```bash
curl https://api.anthropic.com/v1/messages/batches \
    -H 'anthropic-version: 2026-10-21' \
    -H "Authorization: Bearer $ANTHROPIC_API_KEY"
```

#### Response (200)

```json
{
  "data": [
    {
      "id": "msgbatch_013Zva2CMHLNnXjNJJKqJ2EF",
      "archived_at": "2024-08-20T18:37:24.100435Z",
      "cancel_initiated_at": "2024-08-20T18:37:24.100435Z",
      "created_at": "2024-08-20T18:37:24.100435Z",
      "ended_at": "2024-08-20T18:37:24.100435Z",
      "expires_at": "2024-08-20T18:37:24.100435Z",
      "processing_status": "in_progress",
      "request_counts": {
        "canceled": 10,
        "errored": 30,
        "expired": 10,
        "processing": 100,
        "succeeded": 50
      },
      "results_url": "https://api.anthropic.com/v1/messages/batches/msgbatch_013Zva2CMHLNnXjNJJKqJ2EF/results",
      "type": "message_batch"
    }
  ],
  "first_id": "first_id",
  "has_more": true,
  "last_id": "last_id"
}
```

### Example (Claude Platform on AWS)

```bash
curl https://aws-external-anthropic.$AWS_REGION.api.aws/v1/messages/batches \
    -H 'anthropic-version: 2026-10-21' \
    --aws-sigv4 "aws:amz:$AWS_REGION:aws-external-anthropic" \
    --user "$AWS_ACCESS_KEY_ID:$AWS_SECRET_ACCESS_KEY" \
    -H "x-amz-security-token: $AWS_SESSION_TOKEN" \
    -H "anthropic-workspace-id: $ANTHROPIC_AWS_WORKSPACE_ID"
```

### Example (Google Cloud, Anthropic managed)

```bash
curl https://claude.googleapis.com/v1/projects/$ANTHROPIC_GOOGLE_CLOUD_PROJECT/locations/global/workspaces/$ANTHROPIC_GOOGLE_CLOUD_WORKSPACE_ID/invoke/v1/messages/batches \
    -H 'anthropic-version: 2026-10-21' \
    -H "Authorization: Bearer $(gcloud auth application-default print-access-token)"
```

## Cancel a Message Batch

**POST** `/v1/messages/batches/{message_batch_id}/cancel`

Batches may be canceled any time before processing ends. Once cancellation is initiated, the batch enters a `canceling` state, at which time the system may complete any in-progress, non-interruptible requests before finalizing cancellation.

The number of canceled requests is specified in `request_counts`. To determine which requests were canceled, check the individual results within the batch. Note that cancellation may not result in any canceled requests if they were non-interruptible.

Learn more about the Message Batches API in our [user guide](https://platform.claude.com/docs/en/build-with-claude/batch-processing?sdk=http)

### Path parameters

- `message_batch_id: string`

  ID of the Message Batch.

### Headers

- `"anthropic-version": optional string`

  The version of the Claude API you want to use.

  Read more about versioning and our version history [here](https://platform.claude.com/docs/en/api/versioning?sdk=http).

- `"anthropic-beta": optional array of AnthropicBeta`

  Optional header to specify the beta version(s) you want to use.

  - `string`

  - `"computer-use-2024-10-22"`

  - `"computer-use-2025-01-24"`

  - `"output-128k-2025-02-19"`

  - `"mcp-client-2025-04-04"`

  - `"mcp-client-2025-11-20"`

  - `"dev-full-thinking-2025-05-14"`

  - `"interleaved-thinking-2025-05-14"`

  - `"code-execution-2025-05-22"`

  - `"context-1m-2025-08-07"`

  - `"context-management-2025-06-27"`

  - `"model-context-window-exceeded-2025-08-26"`

  - `"fast-mode-2026-02-01"`

  - `"output-300k-2026-03-24"`

  - `"user-profiles-2026-03-24"`

  - `"user-profiles-2026-08-18"`

  - `"user-profiles-2026-09-04"`

  - `"advisor-tool-2026-03-01"`

  - `"managed-agents-2026-04-01"`

  - `"dreaming-2026-04-21"`

  - `"thinking-token-count-2026-05-13"`

  - `"server-side-fallback-2026-06-01"`

  - `"server-side-fallback-2026-07-01"`

  - `"fallback-credit-2026-06-01"`

  - `"fallback-credit-2026-07-01"`

  - `"agent-memory-2026-07-22"`

  - `"mid-conversation-tool-changes-2026-07-01"`

  - `"compact-2026-01-12"`

  - `"computer-use-2025-11-24"`

  - `"mcp-tunnels-2026-06-22"`

  - `"structured-outputs-2025-11-13"`

  - `"task-budgets-2026-03-13"`

  - `"thinking-display-updates-2026-08-18"`

  - `"mid-conversation-output-config-2026-07-01"`

  - `"thinking-binding-controls-2026-08-01"`

  - `"mid-conversation-system-clear-at-2026-08-21"`

  - `"compact-2026-09-04"`

  - `"inline-tools-2026-09-15"`

  - `"mcp-client-2026-09-15"`

  - `"ce-plugins-2026-09-01"`

  - `"spend-limit-reads-2026-09-26"`

  - `"telemetry-destinations-2026-08-11"`

  - `"webhooks-2026-10-07"`

  - `"admin-user-sign-out-2026-10-08"`

  - `"message-threads-2026-08-12"`

  - `"analytics-usage-cost-2026-08-24"`

  - `"experimental-claude-tag-2026-10-21"`

  - `"admin-ip-allowlist-2026-10-22"`

  - `"ce-claude-code-managed-settings-2026-10-06"`

  - `"ce-connectors-2026-09-16"`

  - `"ce-project-tags-2026-10-09"`

  - `"efs-2026-10-01"`

  - `"google-managed-data-controls-2026-09-01"`

  - `"mcp-client-2026-11-21"`

  - `"platform-efs-attestation-2026-11-05"`

  - `"resumption-2026-10-08"`

  - `"thinking-display-titles-2026-12-01"`

  - `"user-profiles-billing-2026-10-01"`

- `"anthropic-workspace-id": optional string`

  Optional header to select the Workspace for this request. The value is a Workspace ID (for example, `wrkspc_011CZkZaBF1tNoB5wlCeusgy`).

  Only needed for credentials that can act on more than one Workspace. A credential that belongs to a specific Workspace may omit it; if sent, it must match that Workspace.

### Returns

- `BetaMessageBatch object`

  - `type: "message_batch"`

    Object type.

    For Message Batches, this is always `"message_batch"`.

    default: message_batch

  - `id: string`

    Unique object identifier.

    The format and length of IDs may change over time.

  - `archived_at: string or null`

    RFC 3339 datetime string representing the time at which the Message Batch was archived and its results became unavailable.

    format: date-time

  - `cancel_initiated_at: string or null`

    RFC 3339 datetime string representing the time at which cancellation was initiated for the Message Batch. Specified only if cancellation was initiated.

    format: date-time

  - `created_at: string`

    RFC 3339 datetime string representing the time at which the Message Batch was created.

    format: date-time

  - `ended_at: string or null`

    RFC 3339 datetime string representing the time at which processing for the Message Batch ended. Specified only once processing ends.

    Processing ends when every request in a Message Batch has either succeeded, errored, canceled, or expired.

    format: date-time

  - `expires_at: string`

    RFC 3339 datetime string representing the time at which the Message Batch will expire and end processing, which is 24 hours after creation.

    format: date-time

  - `processing_status: "in_progress" or "canceling" or "ended"`

    Processing status of the Message Batch.

    - `"in_progress"`

    - `"canceling"`

    - `"ended"`

  - `request_counts: BetaMessageBatchRequestCounts`

    Tallies requests within the Message Batch, categorized by their status.

    Requests start as `processing` and move to one of the other statuses only once processing of the entire batch ends. The sum of all values always matches the total number of requests in the batch.

    - `canceled: number`

      Number of requests in the Message Batch that have been canceled.

      This is zero until processing of the entire Message Batch has ended.

      default: 0

    - `errored: number`

      Number of requests in the Message Batch that encountered an error.

      This is zero until processing of the entire Message Batch has ended.

      default: 0

    - `expired: number`

      Number of requests in the Message Batch that have expired.

      This is zero until processing of the entire Message Batch has ended.

      default: 0

    - `processing: number`

      Number of requests in the Message Batch that are processing.

      default: 0

    - `succeeded: number`

      Number of requests in the Message Batch that have completed successfully.

      This is zero until processing of the entire Message Batch has ended.

      default: 0

  - `results_url: string or null`

    URL to a `.jsonl` file containing the results of the Message Batch requests. Specified only once processing ends.

    Results in the file are not guaranteed to be in the same order as requests. Use the `custom_id` field to match results to requests.

### Errors

Any method can also return the general [HTTP errors](https://platform.claude.com/docs/en/api/errors?sdk=http).

Each code below is the value of `error.details.error_code` in the response body.

- `claude_code_key_creator_not_member` (HTTP status 400)

  The API key belongs to the Claude Code workspace, and the user who created it is no longer a member of the organization or of that workspace.

- `organization_on_hold` (HTTP status 400)

  Anthropic has disabled the organization for trust and safety reasons. An organization disabled for any other reason, such as billing, does not get this code. `appeal_url`, when present, is where the organization can appeal.

### Example

```bash
curl https://api.anthropic.com/v1/messages/batches/$MESSAGE_BATCH_ID/cancel \
    -X POST \
    -H 'Content-Length: 0' \
    -H 'anthropic-version: 2026-10-21' \
    -H "Authorization: Bearer $ANTHROPIC_API_KEY"
```

#### Response (200)

```json
{
  "id": "msgbatch_013Zva2CMHLNnXjNJJKqJ2EF",
  "archived_at": "2024-08-20T18:37:24.100435Z",
  "cancel_initiated_at": "2024-08-20T18:37:24.100435Z",
  "created_at": "2024-08-20T18:37:24.100435Z",
  "ended_at": "2024-08-20T18:37:24.100435Z",
  "expires_at": "2024-08-20T18:37:24.100435Z",
  "processing_status": "in_progress",
  "request_counts": {
    "canceled": 10,
    "errored": 30,
    "expired": 10,
    "processing": 100,
    "succeeded": 50
  },
  "results_url": "https://api.anthropic.com/v1/messages/batches/msgbatch_013Zva2CMHLNnXjNJJKqJ2EF/results",
  "type": "message_batch"
}
```

### Example (Claude Platform on AWS)

```bash
curl https://aws-external-anthropic.$AWS_REGION.api.aws/v1/messages/batches/$MESSAGE_BATCH_ID/cancel \
    -X POST \
    -H 'anthropic-version: 2026-10-21' \
    --aws-sigv4 "aws:amz:$AWS_REGION:aws-external-anthropic" \
    --user "$AWS_ACCESS_KEY_ID:$AWS_SECRET_ACCESS_KEY" \
    -H "x-amz-security-token: $AWS_SESSION_TOKEN" \
    -H "anthropic-workspace-id: $ANTHROPIC_AWS_WORKSPACE_ID"
```

### Example (Google Cloud, Anthropic managed)

```bash
curl https://claude.googleapis.com/v1/projects/$ANTHROPIC_GOOGLE_CLOUD_PROJECT/locations/global/workspaces/$ANTHROPIC_GOOGLE_CLOUD_WORKSPACE_ID/invoke/v1/messages/batches/$MESSAGE_BATCH_ID/cancel \
    -X POST \
    -H 'Content-Length: 0' \
    -H 'anthropic-version: 2026-10-21' \
    -H "Authorization: Bearer $(gcloud auth application-default print-access-token)"
```

## Delete a Message Batch

**DELETE** `/v1/messages/batches/{message_batch_id}`

Delete a Message Batch.

Message Batches can only be deleted once they've finished processing. If you'd like to delete an in-progress batch, you must first cancel it.

Learn more about the Message Batches API in our [user guide](https://platform.claude.com/docs/en/build-with-claude/batch-processing?sdk=http)

### Path parameters

- `message_batch_id: string`

  ID of the Message Batch.

### Headers

- `"anthropic-version": optional string`

  The version of the Claude API you want to use.

  Read more about versioning and our version history [here](https://platform.claude.com/docs/en/api/versioning?sdk=http).

- `"anthropic-beta": optional array of AnthropicBeta`

  Optional header to specify the beta version(s) you want to use.

  - `string`

  - `"computer-use-2024-10-22"`

  - `"computer-use-2025-01-24"`

  - `"output-128k-2025-02-19"`

  - `"mcp-client-2025-04-04"`

  - `"mcp-client-2025-11-20"`

  - `"dev-full-thinking-2025-05-14"`

  - `"interleaved-thinking-2025-05-14"`

  - `"code-execution-2025-05-22"`

  - `"context-1m-2025-08-07"`

  - `"context-management-2025-06-27"`

  - `"model-context-window-exceeded-2025-08-26"`

  - `"fast-mode-2026-02-01"`

  - `"output-300k-2026-03-24"`

  - `"user-profiles-2026-03-24"`

  - `"user-profiles-2026-08-18"`

  - `"user-profiles-2026-09-04"`

  - `"advisor-tool-2026-03-01"`

  - `"managed-agents-2026-04-01"`

  - `"dreaming-2026-04-21"`

  - `"thinking-token-count-2026-05-13"`

  - `"server-side-fallback-2026-06-01"`

  - `"server-side-fallback-2026-07-01"`

  - `"fallback-credit-2026-06-01"`

  - `"fallback-credit-2026-07-01"`

  - `"agent-memory-2026-07-22"`

  - `"mid-conversation-tool-changes-2026-07-01"`

  - `"compact-2026-01-12"`

  - `"computer-use-2025-11-24"`

  - `"mcp-tunnels-2026-06-22"`

  - `"structured-outputs-2025-11-13"`

  - `"task-budgets-2026-03-13"`

  - `"thinking-display-updates-2026-08-18"`

  - `"mid-conversation-output-config-2026-07-01"`

  - `"thinking-binding-controls-2026-08-01"`

  - `"mid-conversation-system-clear-at-2026-08-21"`

  - `"compact-2026-09-04"`

  - `"inline-tools-2026-09-15"`

  - `"mcp-client-2026-09-15"`

  - `"ce-plugins-2026-09-01"`

  - `"spend-limit-reads-2026-09-26"`

  - `"telemetry-destinations-2026-08-11"`

  - `"webhooks-2026-10-07"`

  - `"admin-user-sign-out-2026-10-08"`

  - `"message-threads-2026-08-12"`

  - `"analytics-usage-cost-2026-08-24"`

  - `"experimental-claude-tag-2026-10-21"`

  - `"admin-ip-allowlist-2026-10-22"`

  - `"ce-claude-code-managed-settings-2026-10-06"`

  - `"ce-connectors-2026-09-16"`

  - `"ce-project-tags-2026-10-09"`

  - `"efs-2026-10-01"`

  - `"google-managed-data-controls-2026-09-01"`

  - `"mcp-client-2026-11-21"`

  - `"platform-efs-attestation-2026-11-05"`

  - `"resumption-2026-10-08"`

  - `"thinking-display-titles-2026-12-01"`

  - `"user-profiles-billing-2026-10-01"`

- `"anthropic-workspace-id": optional string`

  Optional header to select the Workspace for this request. The value is a Workspace ID (for example, `wrkspc_011CZkZaBF1tNoB5wlCeusgy`).

  Only needed for credentials that can act on more than one Workspace. A credential that belongs to a specific Workspace may omit it; if sent, it must match that Workspace.

### Returns

- `BetaDeletedMessageBatch object`

  - `type: "message_batch_deleted"`

    Deleted object type.

    For Message Batches, this is always `"message_batch_deleted"`.

    default: message_batch_deleted

  - `message_batch_id: string`

    ID of the Message Batch.

  - `id: string`

    **Deprecated**: Use `message_batch_id` instead; `id` always has the same value.

    ID of the Message Batch.

### Errors

Any method can also return the general [HTTP errors](https://platform.claude.com/docs/en/api/errors?sdk=http).

Each code below is the value of `error.details.error_code` in the response body.

- `claude_code_key_creator_not_member` (HTTP status 400)

  The API key belongs to the Claude Code workspace, and the user who created it is no longer a member of the organization or of that workspace.

- `organization_on_hold` (HTTP status 400)

  Anthropic has disabled the organization for trust and safety reasons. An organization disabled for any other reason, such as billing, does not get this code. `appeal_url`, when present, is where the organization can appeal.

### Example

```bash
curl https://api.anthropic.com/v1/messages/batches/$MESSAGE_BATCH_ID \
    -X DELETE \
    -H 'anthropic-version: 2026-10-21' \
    -H "Authorization: Bearer $ANTHROPIC_API_KEY"
```

#### Response (200)

```json
{
  "id": "msgbatch_013Zva2CMHLNnXjNJJKqJ2EF",
  "message_batch_id": "msgbatch_013Zva2CMHLNnXjNJJKqJ2EF",
  "type": "message_batch_deleted"
}
```

### Example (Claude Platform on AWS)

```bash
curl https://aws-external-anthropic.$AWS_REGION.api.aws/v1/messages/batches/$MESSAGE_BATCH_ID \
    -X DELETE \
    -H 'anthropic-version: 2026-10-21' \
    --aws-sigv4 "aws:amz:$AWS_REGION:aws-external-anthropic" \
    --user "$AWS_ACCESS_KEY_ID:$AWS_SECRET_ACCESS_KEY" \
    -H "x-amz-security-token: $AWS_SESSION_TOKEN" \
    -H "anthropic-workspace-id: $ANTHROPIC_AWS_WORKSPACE_ID"
```

### Example (Google Cloud, Anthropic managed)

```bash
curl https://claude.googleapis.com/v1/projects/$ANTHROPIC_GOOGLE_CLOUD_PROJECT/locations/global/workspaces/$ANTHROPIC_GOOGLE_CLOUD_WORKSPACE_ID/invoke/v1/messages/batches/$MESSAGE_BATCH_ID \
    -X DELETE \
    -H 'anthropic-version: 2026-10-21' \
    -H "Authorization: Bearer $(gcloud auth application-default print-access-token)"
```

## Retrieve Message Batch results

**GET** `/v1/messages/batches/{message_batch_id}/results`

Streams the results of a Message Batch as a `.jsonl` file.

Each line in the file is a JSON object containing the result of a single request in the Message Batch. Results are not guaranteed to be in the same order as requests. Use the `custom_id` field to match results to requests.

Learn more about the Message Batches API in our [user guide](https://platform.claude.com/docs/en/build-with-claude/batch-processing?sdk=http)

### Path parameters

- `message_batch_id: string`

  ID of the Message Batch.

### Headers

- `"anthropic-version": optional string`

  The version of the Claude API you want to use.

  Read more about versioning and our version history [here](https://platform.claude.com/docs/en/api/versioning?sdk=http).

- `"anthropic-beta": optional array of AnthropicBeta`

  Optional header to specify the beta version(s) you want to use.

  - `string`

  - `"computer-use-2024-10-22"`

  - `"computer-use-2025-01-24"`

  - `"output-128k-2025-02-19"`

  - `"mcp-client-2025-04-04"`

  - `"mcp-client-2025-11-20"`

  - `"dev-full-thinking-2025-05-14"`

  - `"interleaved-thinking-2025-05-14"`

  - `"code-execution-2025-05-22"`

  - `"context-1m-2025-08-07"`

  - `"context-management-2025-06-27"`

  - `"model-context-window-exceeded-2025-08-26"`

  - `"fast-mode-2026-02-01"`

  - `"output-300k-2026-03-24"`

  - `"user-profiles-2026-03-24"`

  - `"user-profiles-2026-08-18"`

  - `"user-profiles-2026-09-04"`

  - `"advisor-tool-2026-03-01"`

  - `"managed-agents-2026-04-01"`

  - `"dreaming-2026-04-21"`

  - `"thinking-token-count-2026-05-13"`

  - `"server-side-fallback-2026-06-01"`

  - `"server-side-fallback-2026-07-01"`

  - `"fallback-credit-2026-06-01"`

  - `"fallback-credit-2026-07-01"`

  - `"agent-memory-2026-07-22"`

  - `"mid-conversation-tool-changes-2026-07-01"`

  - `"compact-2026-01-12"`

  - `"computer-use-2025-11-24"`

  - `"mcp-tunnels-2026-06-22"`

  - `"structured-outputs-2025-11-13"`

  - `"task-budgets-2026-03-13"`

  - `"thinking-display-updates-2026-08-18"`

  - `"mid-conversation-output-config-2026-07-01"`

  - `"thinking-binding-controls-2026-08-01"`

  - `"mid-conversation-system-clear-at-2026-08-21"`

  - `"compact-2026-09-04"`

  - `"inline-tools-2026-09-15"`

  - `"mcp-client-2026-09-15"`

  - `"ce-plugins-2026-09-01"`

  - `"spend-limit-reads-2026-09-26"`

  - `"telemetry-destinations-2026-08-11"`

  - `"webhooks-2026-10-07"`

  - `"admin-user-sign-out-2026-10-08"`

  - `"message-threads-2026-08-12"`

  - `"analytics-usage-cost-2026-08-24"`

  - `"experimental-claude-tag-2026-10-21"`

  - `"admin-ip-allowlist-2026-10-22"`

  - `"ce-claude-code-managed-settings-2026-10-06"`

  - `"ce-connectors-2026-09-16"`

  - `"ce-project-tags-2026-10-09"`

  - `"efs-2026-10-01"`

  - `"google-managed-data-controls-2026-09-01"`

  - `"mcp-client-2026-11-21"`

  - `"platform-efs-attestation-2026-11-05"`

  - `"resumption-2026-10-08"`

  - `"thinking-display-titles-2026-12-01"`

  - `"user-profiles-billing-2026-10-01"`

- `"anthropic-workspace-id": optional string`

  Optional header to select the Workspace for this request. The value is a Workspace ID (for example, `wrkspc_011CZkZaBF1tNoB5wlCeusgy`).

  Only needed for credentials that can act on more than one Workspace. A credential that belongs to a specific Workspace may omit it; if sent, it must match that Workspace.

### Returns

- `BetaMessageBatchIndividualResponse object`

  This is a single line in the response `.jsonl` file and does not represent the response as a whole.

  - `custom_id: string`

    Developer-provided ID created for each request in a Message Batch. Useful for matching results to requests, as results may be given out of request order.

    Must be unique for each request within the Message Batch.

  - `result: BetaMessageBatchResult`

    Processing result for this request.

    Contains a Message output if processing was successful, an error response if processing failed, or the reason why processing was not attempted, such as cancellation or expiration.

    - `BetaMessageBatchSucceededResult object`

      - `type: "succeeded"`

        default: succeeded

      - `message: BetaMessage`

        - `type: "message"`

          Object type.

          For Messages, this is always `"message"`.

          default: message

        - `id: string`

          Unique object identifier.

          The format and length of IDs may change over time.

        - `container: BetaContainer or null`

          Information about the container used in this request.

          This will be non-null if a container tool (e.g. code execution) was used.

          - `id: string`

            Identifier for the container used in this request

          - `expires_at: string`

            The time at which the container will expire.

            format: date-time

          - `skills: array of BetaContainerSkill or null`

            Skills loaded in the container

            - `type: "anthropic" or "custom"`

              Type of skill - either 'anthropic' (built-in) or 'custom' (user-defined)

              - `"anthropic"`

              - `"custom"`

            - `skill_id: string`

              Skill ID

              minLength: 1, maxLength: 64

            - `version: string`

              The resolved version: a skill version ID for custom skills.

              minLength: 1, maxLength: 64

        - `content: array of BetaContentBlock`

          Content generated by the model.

          This is an array of content blocks, each of which has a `type` that determines its shape.

          Example:

          ```json
          [{"type": "text", "text": "Hi, I'm Claude."}]
          ```

          If the request input `messages` ended with an `assistant` turn, then the response `content` will continue directly from that last turn. You can use this to constrain the model's output.

          For example, if the input `messages` were:

          ```json
          [
            {"role": "user", "content": "What's the Greek name for Sun? (A) Sol (B) Helios (C) Sun"},
            {"role": "assistant", "content": "The best answer is ("}
          ]
          ```

          Then the response `content` might be:

          ```json
          [{"type": "text", "text": "B)"}]
          ```

          - `BetaTextBlock object`

            - `type: "text"`

              default: text

            - `citations: array of BetaTextCitation or null`

              Citations supporting the text block.

              The type of citation returned will depend on the type of document being cited. Citing a PDF results in `page_location`, plain text results in `char_location`, and content document results in `content_block_location`.

              - `BetaCitationCharLocation object`

                - `type: "char_location"`

                  default: char_location

                - `cited_text: string`

                - `document_index: number`

                  minimum: 0

                - `document_title: string or null`

                - `end_char_index: number`

                - `file_id: string or null`

                - `start_char_index: number`

                  minimum: 0

              - `BetaCitationPageLocation object`

                - `type: "page_location"`

                  default: page_location

                - `cited_text: string`

                - `document_index: number`

                  minimum: 0

                - `document_title: string or null`

                - `end_page_number: number`

                - `file_id: string or null`

                - `start_page_number: number`

                  minimum: 1

              - `BetaCitationContentBlockLocation object`

                - `type: "content_block_location"`

                  default: content_block_location

                - `cited_text: string`

                  The full text of the cited block range, concatenated.

                  Always equals the contents of `content[start_block_index:end_block_index]` joined together. The text block is the minimal citable unit; this field is never a substring of a single block. Not counted toward output tokens, and not counted toward input tokens when sent back in subsequent turns.

                - `document_index: number`

                  minimum: 0

                - `document_title: string or null`

                - `end_block_index: number`

                  Exclusive 0-based end index of the cited block range in the source's `content` array.

                  Always greater than `start_block_index`; a single-block citation has `end_block_index = start_block_index + 1`.

                - `file_id: string or null`

                - `start_block_index: number`

                  0-based index of the first cited block in the source's `content` array.

                  minimum: 0

              - `BetaCitationsWebSearchResultLocation object`

                - `type: "web_search_result_location"`

                  default: web_search_result_location

                - `cited_text: string`

                - `encrypted_index: string`

                - `title: string or null`

                  maxLength: 512

                - `url: string`

              - `BetaCitationSearchResultLocation object`

                - `type: "search_result_location"`

                  default: search_result_location

                - `cited_text: string`

                  The full text of the cited block range, concatenated.

                  Always equals the contents of `content[start_block_index:end_block_index]` joined together. The text block is the minimal citable unit; this field is never a substring of a single block. Not counted toward output tokens, and not counted toward input tokens when sent back in subsequent turns.

                - `end_block_index: number`

                  Exclusive 0-based end index of the cited block range in the source's `content` array.

                  Always greater than `start_block_index`; a single-block citation has `end_block_index = start_block_index + 1`.

                - `search_result_index: number`

                  0-based index of the cited search result among all `search_result` content blocks in the request, in the order they appear across messages and tool results.

                  Counted separately from `document_index`; server-side web search results are not included in this count.

                  minimum: 0

                - `source: string`

                - `start_block_index: number`

                  0-based index of the first cited block in the source's `content` array.

                  minimum: 0

                - `title: string or null`

            - `text: string`

          - `BetaThinkingBlock object`

            - `type: "thinking"`

              default: thinking

            - `signature: string`

              A value used to verify that this thinking block was generated by Claude when it is passed back to the API.

              This is an opaque field and should not be interpreted or parsed. When passing thinking blocks back to the API (required when using tools with extended thinking), pass them back exactly as received, with this field intact.

              See [extended thinking](https://platform.claude.com/docs/en/build-with-claude/extended-thinking?sdk=http) for details.

            - `thinking: string`

              The text of Claude's thinking process for this block.

          - `BetaRedactedThinkingBlock object`

            - `type: "redacted_thinking"`

              default: redacted_thinking

            - `data: string`

              The contents of this redacted thinking block, returned when portions of the model's thinking were safety-redacted. This field is opaque and encrypted, with no readable content.

              Pass `redacted_thinking` blocks back to the API unchanged when continuing a multi-turn conversation.

              See [extended thinking](https://platform.claude.com/docs/en/build-with-claude/extended-thinking?sdk=http#redacted-thinking-blocks) for details.

          - `BetaToolUseBlock object`

            - `type: "tool_use"`

              default: tool_use

            - `id: string`

              pattern: ^[a-zA-Z0-9_-]+$

            - `input: map[unknown]`

            - `name: string`

              minLength: 1

            - `caller: optional BetaDirectCaller or BetaServerToolCaller or BetaServerToolCaller20260120`

              - `BetaDirectCaller object`

                Tool invocation directly from the model.

                - `type: "direct"`

              - `BetaServerToolCaller object`

                Tool invocation generated by a server-side tool.

                - `type: "code_execution_20250825"`

                - `tool_id: string`

                  pattern: ^srvtoolu_[a-zA-Z0-9_]+$

              - `BetaServerToolCaller20260120 object`

                - `type: "code_execution_20260120"`

                - `tool_id: string`

                  pattern: ^srvtoolu_[a-zA-Z0-9_]+$

            - `toolset_name: optional string or null`

              For a toolset member tool_use, the toolset family.

              minLength: 1, maxLength: 64, pattern: ^[a-zA-Z0-9_-]+$

          - `BetaServerToolUseBlock object`

            - `type: "server_tool_use"`

              default: server_tool_use

            - `id: string`

              pattern: ^srvtoolu_[a-zA-Z0-9_]+$

            - `input: map[unknown]`

            - `name: "advisor" or "web_search" or "web_fetch" or 5 more`

              - `"advisor"`

              - `"web_search"`

              - `"web_fetch"`

              - `"code_execution"`

              - `"bash_code_execution"`

              - `"text_editor_code_execution"`

              - `"tool_search_tool_regex"`

              - `"tool_search_tool_bm25"`

            - `caller: optional BetaDirectCaller or BetaServerToolCaller or BetaServerToolCaller20260120`

              - `BetaDirectCaller object`

                Tool invocation directly from the model.

              - `BetaServerToolCaller object`

                Tool invocation generated by a server-side tool.

              - `BetaServerToolCaller20260120 object`

          - `BetaWebSearchToolResultBlock object`

            - `type: "web_search_tool_result"`

              default: web_search_tool_result

            - `content: BetaWebSearchToolResultBlockContent`

              - `BetaWebSearchToolResultErrorObject object`

                - `type: "web_search_tool_result_error"`

                  default: web_search_tool_result_error

                - `error_code: BetaWebSearchToolResultErrorCode`

                  - `"invalid_tool_input"`

                  - `"unavailable"`

                  - `"max_uses_exceeded"`

                  - `"too_many_requests"`

                  - `"query_too_long"`

                  - `"request_too_large"`

              - `array of BetaWebSearchResultBlock`

                - `type: "web_search_result"`

                  default: web_search_result

                - `encrypted_content: string`

                - `page_age: string or null`

                - `title: string`

                - `url: string`

            - `tool_use_id: string`

              pattern: ^srvtoolu_[a-zA-Z0-9_]+$

            - `caller: optional BetaDirectCaller or BetaServerToolCaller or BetaServerToolCaller20260120`

              - `BetaDirectCaller object`

                Tool invocation directly from the model.

              - `BetaServerToolCaller object`

                Tool invocation generated by a server-side tool.

              - `BetaServerToolCaller20260120 object`

          - `BetaWebFetchToolResultBlock object`

            - `type: "web_fetch_tool_result"`

              default: web_fetch_tool_result

            - `content: BetaWebFetchToolResultErrorBlock or BetaWebFetchBlock`

              - `BetaWebFetchToolResultErrorBlock object`

                - `type: "web_fetch_tool_result_error"`

                  default: web_fetch_tool_result_error

                - `error_code: BetaWebFetchToolResultErrorCode`

                  - `"invalid_tool_input"`

                  - `"url_too_long"`

                  - `"url_not_allowed"`

                  - `"url_not_in_prior_context"`

                  - `"url_not_accessible"`

                  - `"unsupported_content_type"`

                  - `"too_many_requests"`

                  - `"max_uses_exceeded"`

                  - `"unavailable"`

                  - `"content_too_large"`

              - `BetaWebFetchBlock object`

                - `type: "web_fetch_result"`

                  default: web_fetch_result

                - `content: BetaDocumentBlock`

                  - `type: "document"`

                    default: document

                  - `citations: BetaCitationConfig or null`

                    Citation configuration for the document

                    - `enabled: boolean`

                      default: false

                  - `source: BetaBase64PDFSource or BetaPlainTextSource`

                    - `BetaBase64PDFSource object`

                      - `type: "base64"`

                      - `data: string`

                        format: byte

                      - `media_type: "application/pdf"`

                    - `BetaPlainTextSource object`

                      - `type: "text"`

                      - `data: string`

                      - `media_type: "text/plain"`

                  - `title: string or null`

                    The title of the document

                - `retrieved_at: string or null`

                  ISO 8601 timestamp when the content was retrieved

                - `url: string`

                  Fetched content URL

            - `tool_use_id: string`

              pattern: ^srvtoolu_[a-zA-Z0-9_]+$

            - `caller: optional BetaDirectCaller or BetaServerToolCaller or BetaServerToolCaller20260120`

              - `BetaDirectCaller object`

                Tool invocation directly from the model.

              - `BetaServerToolCaller object`

                Tool invocation generated by a server-side tool.

              - `BetaServerToolCaller20260120 object`

          - `BetaAdvisorToolResultBlock object`

            - `type: "advisor_tool_result"`

              default: advisor_tool_result

            - `content: BetaAdvisorToolResultErrorObject or BetaAdvisorResultBlock or BetaAdvisorRedactedResultBlock`

              - `BetaAdvisorToolResultErrorObject object`

                - `type: "advisor_tool_result_error"`

                  default: advisor_tool_result_error

                - `error_code: "max_uses_exceeded" or "prompt_too_long" or "too_many_requests" or 4 more`

                  - `"max_uses_exceeded"`

                  - `"prompt_too_long"`

                  - `"too_many_requests"`

                  - `"overloaded"`

                  - `"unavailable"`

                  - `"execution_time_exceeded"`

                  - `"model_not_found"`

              - `BetaAdvisorResultBlock object`

                - `type: "advisor_result"`

                  default: advisor_result

                - `stop_reason: string or null`

                  The advisor sub-inference's stop reason (same values as the top-level message `stop_reason`). `max_tokens` indicates the advisor's output was truncated at the tool's `max_tokens` value or the advisor model's policy cap.

                - `text: string`

              - `BetaAdvisorRedactedResultBlock object`

                - `type: "advisor_redacted_result"`

                  default: advisor_redacted_result

                - `encrypted_content: string`

                  Opaque blob containing the advisor's output. Round-trip verbatim; do not inspect or modify.

                - `stop_reason: string or null`

                  The advisor sub-inference's stop reason (same values as the top-level message `stop_reason`).

            - `tool_use_id: string`

              pattern: ^srvtoolu_[a-zA-Z0-9_]+$

          - `BetaCodeExecutionToolResultBlock object`

            - `type: "code_execution_tool_result"`

              default: code_execution_tool_result

            - `content: BetaCodeExecutionToolResultBlockContent`

              - `BetaCodeExecutionToolResultErrorObject object`

                - `type: "code_execution_tool_result_error"`

                  default: code_execution_tool_result_error

                - `error_code: BetaCodeExecutionToolResultErrorCode`

                  - `"invalid_tool_input"`

                  - `"unavailable"`

                  - `"too_many_requests"`

                  - `"execution_time_exceeded"`

              - `BetaCodeExecutionResultBlock object`

                - `type: "code_execution_result"`

                  default: code_execution_result

                - `content: array of BetaCodeExecutionOutputBlock`

                  - `type: "code_execution_output"`

                    default: code_execution_output

                  - `file_id: string`

                - `return_code: number`

                - `stderr: string`

                - `stdout: string`

              - `BetaEncryptedCodeExecutionResultBlock object`

                The output and exit code of Python code that Claude ran with the code execution tool, with standard output in encrypted form.

                The API returns this block in place of `code_execution_result` when the code called the web search tool.

                See the [programmatic tool calling guide](https://platform.claude.com/docs/en/agents-and-tools/tool-use/programmatic-tool-calling?sdk=http) to learn more about programmatic tool calling.

                - `type: "encrypted_code_execution_result"`

                  default: encrypted_code_execution_result

                - `content: array of BetaCodeExecutionOutputBlock`

                  - `type: "code_execution_output"`

                    default: code_execution_output

                  - `file_id: string`

                - `encrypted_stdout: string`

                - `return_code: number`

                - `stderr: string`

            - `tool_use_id: string`

              pattern: ^srvtoolu_[a-zA-Z0-9_]+$

          - `BetaBashCodeExecutionToolResultBlock object`

            - `type: "bash_code_execution_tool_result"`

              default: bash_code_execution_tool_result

            - `content: BetaBashCodeExecutionToolResultErrorObject or BetaBashCodeExecutionResultBlock`

              - `BetaBashCodeExecutionToolResultErrorObject object`

                - `type: "bash_code_execution_tool_result_error"`

                  default: bash_code_execution_tool_result_error

                - `error_code: "invalid_tool_input" or "unavailable" or "too_many_requests" or 2 more`

                  - `"invalid_tool_input"`

                  - `"unavailable"`

                  - `"too_many_requests"`

                  - `"execution_time_exceeded"`

                  - `"output_file_too_large"`

              - `BetaBashCodeExecutionResultBlock object`

                - `type: "bash_code_execution_result"`

                  default: bash_code_execution_result

                - `content: array of BetaBashCodeExecutionOutputBlock`

                  - `type: "bash_code_execution_output"`

                    default: bash_code_execution_output

                  - `file_id: string`

                - `return_code: number`

                - `stderr: string`

                - `stdout: string`

            - `tool_use_id: string`

              pattern: ^srvtoolu_[a-zA-Z0-9_]+$

          - `BetaTextEditorCodeExecutionToolResultBlock object`

            - `type: "text_editor_code_execution_tool_result"`

              default: text_editor_code_execution_tool_result

            - `content: BetaTextEditorCodeExecutionToolResultErrorObject or BetaTextEditorCodeExecutionViewResultBlock or BetaTextEditorCodeExecutionCreateResultBlock or BetaTextEditorCodeExecutionStrReplaceResultBlock`

              - `BetaTextEditorCodeExecutionToolResultErrorObject object`

                - `type: "text_editor_code_execution_tool_result_error"`

                  default: text_editor_code_execution_tool_result_error

                - `error_code: "invalid_tool_input" or "unavailable" or "too_many_requests" or 2 more`

                  - `"invalid_tool_input"`

                  - `"unavailable"`

                  - `"too_many_requests"`

                  - `"execution_time_exceeded"`

                  - `"file_not_found"`

                - `error_message: string or null`

              - `BetaTextEditorCodeExecutionViewResultBlock object`

                - `type: "text_editor_code_execution_view_result"`

                  default: text_editor_code_execution_view_result

                - `content: string`

                - `file_type: "text" or "image" or "pdf"`

                  - `"text"`

                  - `"image"`

                  - `"pdf"`

                - `num_lines: number or null`

                - `start_line: number or null`

                - `total_lines: number or null`

              - `BetaTextEditorCodeExecutionCreateResultBlock object`

                - `type: "text_editor_code_execution_create_result"`

                  default: text_editor_code_execution_create_result

                - `is_file_update: boolean`

              - `BetaTextEditorCodeExecutionStrReplaceResultBlock object`

                - `type: "text_editor_code_execution_str_replace_result"`

                  default: text_editor_code_execution_str_replace_result

                - `lines: array of string or null`

                - `new_lines: number or null`

                - `new_start: number or null`

                - `old_lines: number or null`

                - `old_start: number or null`

            - `tool_use_id: string`

              pattern: ^srvtoolu_[a-zA-Z0-9_]+$

          - `BetaToolSearchToolResultBlock object`

            - `type: "tool_search_tool_result"`

              default: tool_search_tool_result

            - `content: BetaToolSearchToolResultErrorObject or BetaToolSearchToolSearchResultBlock`

              - `BetaToolSearchToolResultErrorObject object`

                - `type: "tool_search_tool_result_error"`

                  default: tool_search_tool_result_error

                - `error_code: "invalid_tool_input" or "unavailable" or "too_many_requests" or "execution_time_exceeded"`

                  - `"invalid_tool_input"`

                  - `"unavailable"`

                  - `"too_many_requests"`

                  - `"execution_time_exceeded"`

                - `error_message: string or null`

              - `BetaToolSearchToolSearchResultBlock object`

                - `type: "tool_search_tool_search_result"`

                  default: tool_search_tool_search_result

                - `tool_references: array of BetaToolReferenceBlock`

                  - `type: "tool_reference"`

                    default: tool_reference

                  - `tool_name: string`

                    minLength: 1, maxLength: 256, pattern: ^[a-zA-Z0-9_-]{1,256}$

            - `tool_use_id: string`

              pattern: ^srvtoolu_[a-zA-Z0-9_]+$

          - `BetaMCPToolUseBlock object`

            - `type: "mcp_tool_use"`

              default: mcp_tool_use

            - `id: string`

              pattern: ^[a-zA-Z0-9_-]+$

            - `input: map[unknown]`

            - `name: string`

              The name of the MCP tool

            - `server_name: string`

              The name of the MCP server

          - `BetaMCPToolResultBlock object`

            - `type: "mcp_tool_result"`

              default: mcp_tool_result

            - `content: string or array of BetaMCPToolResultContent`

              - `string`

              - `BetaMCPToolResultBlockContent = array of BetaMCPToolResultContent`

                - `BetaTextBlock object`

                - `BetaMCPToolResultImageBlock object`

                  An image that an MCP tool returned. A `text` block takes the place of an image that is left out.

                  - `type: "image"`

                    default: image

                  - `source: BetaBase64ImageSource`

                    The image's media type and base64 data.

                    - `BetaBase64ImageSource object`

                      - `type: "base64"`

                      - `data: string`

                        format: byte

                      - `media_type: "image/jpeg" or "image/png" or "image/gif" or "image/webp"`

                        - `"image/jpeg"`

                        - `"image/png"`

                        - `"image/gif"`

                        - `"image/webp"`

            - `is_error: boolean`

              default: false

            - `tool_use_id: string`

              pattern: ^[a-zA-Z0-9_-]+$

          - `BetaContainerUploadBlock object`

            Response model for a file uploaded to the container.

            - `type: "container_upload"`

              default: container_upload

            - `file_id: string`

          - `BetaCompactionBlock object`

            A summary that stands in for the messages it summarizes.

            A block that carries a `signature` (the compact-2026-09-04 beta) never has
            null content. A block without a `signature` has null content when no
            summary was produced. A block with null content can be sent back as
            returned, and the server ignores it.

            - `type: "compaction"`

              default: compaction

            - `content: string or null`

              The summary text, or null when no summary was produced. Never null on a block that carries a `signature`.

            - `encrypted_content: string or null`

              Opaque metadata from prior compaction, to be round-tripped verbatim

            - `signature: optional string or null`

              Signature over the summary, to be sent back with the block verbatim

            - `tool_changes: optional array of BetaResponseToolAdditionBlock or BetaResponseToolRemovalBlock or null`

              Under compact-2026-09-04, the `tool_addition` and `tool_removal` blocks that take the request's `tools` to the tool set in effect when the summarized messages end. Absent, never `[]`, when those messages held no tool block or the server did not record the changes. The request's `tools` then apply after the summary, and a caller that still needs the changes sends them itself in a `role: "system"` message after the block. Send the block back unchanged. `null` and `[]` sent back mean absent.

              - `BetaResponseToolAdditionBlock object`

                An entry of a `compaction` block's `tool_changes`: a tool the
                compacted range made available, as a reference to a `tools` entry or
                MCP toolset, or as the tool definition in effect at the end of the
                range, by value. Send it back unchanged.

                - `type: "tool_addition"`

                  default: tool_addition

                - `tool: BetaResponseToolChangeToolReference or BetaResponseToolChangeMCPToolReference or BetaResponseToolChangeMCPToolsetReference or BetaToolChangeToolDefinition`

                  The tool made available: a reference to a `tools` entry or MCP toolset, or a `tool_definition` carrying the definition by value.

                  - `BetaResponseToolChangeToolReference object`

                    Reference to a single tool, by the name the model uses to call it, as
                    a `compaction` block's `tool_changes` entry reports it: a tool
                    declared in `tools` or defined by an earlier `tool_addition` block.
                    Send it back unchanged with the block.

                    - `type: "tool_reference"`

                      default: tool_reference

                    - `name: string`

                  - `BetaResponseToolChangeMCPToolReference object`

                    Reference to a single MCP tool, by its server and its name on that
                    server, as a `compaction` block's `tool_changes` entry reports it.
                    Send it back unchanged with the block.

                    - `type: "mcp_tool_reference"`

                      default: mcp_tool_reference

                    - `name: string`

                    - `server_name: string`

                  - `BetaResponseToolChangeMCPToolsetReference object`

                    Reference to every tool in the named MCP server's toolset, as a
                    `compaction` block's `tool_changes` entry reports it. Send it back
                    unchanged with the block.

                    - `type: "mcp_toolset_reference"`

                      default: mcp_toolset_reference

                    - `server_name: string`

                  - `BetaToolChangeToolDefinition object`

                    A tool defined by value, as a `compaction` block's `tool_changes` entry
                    reports it: `definition` is the tool's definition as it was sent, in the
                    form of a `tools` entry, without `cache_control`. Send it back unchanged
                    with the block.

                    - `type: "tool_definition"`

                      default: tool_definition

                    - `definition: BetaResponseToolUnion`

                      - `BetaResponseTool object`

                        A custom tool definition, as sent.

                        - `type: optional "custom" or null`

                        - `input_schema: BetaResponseToolInputSchema`

                          [JSON schema](https://json-schema.org/draft/2020-12) for this tool's input.

                          This defines the shape of the `input` that your tool accepts and that the model will produce.

                          - `type: "object"`

                          - `properties: optional map[unknown] or null`

                          - `required: optional array of string or null`

                        - `name: string`

                          Name of the tool.

                          This is how the tool will be called by the model and in `tool_use` blocks.

                          minLength: 1, maxLength: 128, pattern: ^[a-zA-Z0-9_-]{1,128}$

                        - `allowed_callers: optional array of "direct" or "code_execution_20250825" or "code_execution_20260120" or "code_execution_20260521"`

                          - `"direct"`

                          - `"code_execution_20250825"`

                          - `"code_execution_20260120"`

                          - `"code_execution_20260521"`

                        - `defer_loading: optional boolean`

                          If true, tool will not be included in initial system prompt. Only loaded when returned via tool_reference from tool search.

                        - `description: optional string`

                          Description of what this tool does.

                          Tool descriptions should be as detailed as possible. The more information that the model has about what the tool is and how to use it, the better it will perform. You can use natural language descriptions to reinforce important aspects of the tool input JSON schema.

                        - `eager_input_streaming: optional boolean or null`

                          Enable eager input streaming for this tool. When true, tool input parameters will be streamed incrementally as they are generated, and types will be inferred on-the-fly rather than buffering the full JSON output. When false, streaming is disabled for this tool even if the fine-grained-tool-streaming beta is active. When null (default), uses the default behavior based on beta headers.

                        - `input_examples: optional array of map[unknown]`

                        - `strict: optional boolean`

                          When true, guarantees schema validation on tool names and inputs

                      - `BetaToolBash20241022 object`

                        - `type: "bash_20241022"`

                        - `name: "bash"`

                          Name of the tool.

                          This is how the tool will be called by the model and in `tool_use` blocks.

                        - `allowed_callers: optional array of "direct" or "code_execution_20250825" or "code_execution_20260120" or "code_execution_20260521"`

                          - `"direct"`

                          - `"code_execution_20250825"`

                          - `"code_execution_20260120"`

                          - `"code_execution_20260521"`

                        - `cache_control: optional BetaCacheControlEphemeral or null`

                          Create a cache control breakpoint at this content block.

                          - `type: "ephemeral"`

                          - `ttl: optional "5m" or "1h"`

                            The time-to-live for the cache control breakpoint.

                            This may be one the following values:

                            - `5m`: 5 minutes
                            - `1h`: 1 hour

                            Defaults to `5m`. See [prompt caching pricing](https://platform.claude.com/docs/en/build-with-claude/prompt-caching?sdk=http) for details.

                            - `"5m"`

                            - `"1h"`

                        - `defer_loading: optional boolean`

                          If true, tool will not be included in initial system prompt. Only loaded when returned via tool_reference from tool search.

                        - `input_examples: optional array of map[unknown]`

                        - `strict: optional boolean`

                          When true, guarantees schema validation on tool names and inputs

                      - `BetaToolBash20250124 object`

                        - `type: "bash_20250124"`

                        - `name: "bash"`

                          Name of the tool.

                          This is how the tool will be called by the model and in `tool_use` blocks.

                        - `allowed_callers: optional array of "direct" or "code_execution_20250825" or "code_execution_20260120" or "code_execution_20260521"`

                          - `"direct"`

                          - `"code_execution_20250825"`

                          - `"code_execution_20260120"`

                          - `"code_execution_20260521"`

                        - `cache_control: optional BetaCacheControlEphemeral or null`

                          Create a cache control breakpoint at this content block.

                        - `defer_loading: optional boolean`

                          If true, tool will not be included in initial system prompt. Only loaded when returned via tool_reference from tool search.

                        - `input_examples: optional array of map[unknown]`

                        - `strict: optional boolean`

                          When true, guarantees schema validation on tool names and inputs

                      - `BetaCodeExecutionTool20250522 object`

                        - `type: "code_execution_20250522"`

                        - `name: "code_execution"`

                          Name of the tool.

                          This is how the tool will be called by the model and in `tool_use` blocks.

                        - `allowed_callers: optional array of "direct" or "code_execution_20250825" or "code_execution_20260120" or "code_execution_20260521"`

                          - `"direct"`

                          - `"code_execution_20250825"`

                          - `"code_execution_20260120"`

                          - `"code_execution_20260521"`

                        - `cache_control: optional BetaCacheControlEphemeral or null`

                          Create a cache control breakpoint at this content block.

                        - `defer_loading: optional boolean`

                          If true, tool will not be included in initial system prompt. Only loaded when returned via tool_reference from tool search.

                        - `strict: optional boolean`

                          When true, guarantees schema validation on tool names and inputs

                      - `BetaCodeExecutionTool20250825 object`

                        - `type: "code_execution_20250825"`

                        - `name: "code_execution"`

                          Name of the tool.

                          This is how the tool will be called by the model and in `tool_use` blocks.

                        - `allowed_callers: optional array of "direct" or "code_execution_20250825" or "code_execution_20260120" or "code_execution_20260521"`

                          - `"direct"`

                          - `"code_execution_20250825"`

                          - `"code_execution_20260120"`

                          - `"code_execution_20260521"`

                        - `cache_control: optional BetaCacheControlEphemeral or null`

                          Create a cache control breakpoint at this content block.

                        - `defer_loading: optional boolean`

                          If true, tool will not be included in initial system prompt. Only loaded when returned via tool_reference from tool search.

                        - `strict: optional boolean`

                          When true, guarantees schema validation on tool names and inputs

                      - `BetaCodeExecutionTool20260120 object`

                        A `tools` entry for the code execution tool, version `code_execution_20260120`. It adds REPL state persistence to version `code_execution_20250825`.

                        REPL state persistence applies with programmatic tool calling. With it, the Python interpreter state, such as variable bindings, persists across requests that reuse the container.

                        See the [code execution tool guide](https://platform.claude.com/docs/en/agents-and-tools/tool-use/code-execution-tool?sdk=http#tool-versions) to learn what each tool version adds.

                        - `type: "code_execution_20260120"`

                        - `name: "code_execution"`

                          Name of the tool.

                          This is how the tool will be called by the model and in `tool_use` blocks.

                        - `allowed_callers: optional array of "direct" or "code_execution_20250825" or "code_execution_20260120" or "code_execution_20260521"`

                          - `"direct"`

                          - `"code_execution_20250825"`

                          - `"code_execution_20260120"`

                          - `"code_execution_20260521"`

                        - `cache_control: optional BetaCacheControlEphemeral or null`

                          Create a cache control breakpoint at this content block.

                        - `defer_loading: optional boolean`

                          If true, tool will not be included in initial system prompt. Only loaded when returned via tool_reference from tool search.

                        - `strict: optional boolean`

                          When true, guarantees schema validation on tool names and inputs

                      - `BetaCodeExecutionTool20260521 object`

                        Code execution tool with REPL state persistence.

                        - `type: "code_execution_20260521"`

                        - `name: "code_execution"`

                          Name of the tool.

                          This is how the tool will be called by the model and in `tool_use` blocks.

                        - `allowed_callers: optional array of "direct" or "code_execution_20250825" or "code_execution_20260120" or "code_execution_20260521"`

                          - `"direct"`

                          - `"code_execution_20250825"`

                          - `"code_execution_20260120"`

                          - `"code_execution_20260521"`

                        - `cache_control: optional BetaCacheControlEphemeral or null`

                          Create a cache control breakpoint at this content block.

                        - `defer_loading: optional boolean`

                          If true, tool will not be included in initial system prompt. Only loaded when returned via tool_reference from tool search.

                        - `strict: optional boolean`

                          When true, guarantees schema validation on tool names and inputs

                      - `BetaBrowserToolset20260801 object`

                        The browser toolset: a single `tools[]` entry (carrying no
                        `name`) that declares the browser tool family. The model is served
                        the family's tool with any members disabled via `configs` removed
                        from its schema.

                        - `type: "browser_toolset_20260801"`

                        - `cache_control: optional BetaCacheControlEphemeral or null`

                          Create a cache control breakpoint at this content block.

                        - `configs: optional BetaBrowserToolsetConfigs or null`

                          Sparse per-member overrides, keyed by member name. Absent, null, and {} are equivalent; a member's defaults apply wherever its key is absent.

                          - `type: optional BetaBrowserTypeConfig or null`

                            `type`'s config overrides.

                            - `defer_loading: optional boolean or null`

                              Defer loading for this member. Must resolve to the same value on every enabled member of the toolset.

                            - `enabled: optional boolean or null`

                              Whether this member is offered to the model. Default is per member, per the toolset's documentation. A member whose enabled resolves false is withheld from the served schema.

                          - `close_tab: optional BetaBrowserCloseTabConfig or null`

                            `close_tab`'s config overrides.

                            - `defer_loading: optional boolean or null`

                              Defer loading for this member. Must resolve to the same value on every enabled member of the toolset.

                            - `enabled: optional boolean or null`

                              Whether this member is offered to the model. Default is per member, per the toolset's documentation. A member whose enabled resolves false is withheld from the served schema.

                          - `double_click: optional BetaBrowserDoubleClickConfig or null`

                            `double_click`'s config overrides.

                            - `defer_loading: optional boolean or null`

                              Defer loading for this member. Must resolve to the same value on every enabled member of the toolset.

                            - `enabled: optional boolean or null`

                              Whether this member is offered to the model. Default is per member, per the toolset's documentation. A member whose enabled resolves false is withheld from the served schema.

                          - `file_upload: optional BetaBrowserFileUploadConfig or null`

                            `file_upload`'s config overrides.

                            - `defer_loading: optional boolean or null`

                              Defer loading for this member. Must resolve to the same value on every enabled member of the toolset.

                            - `enabled: optional boolean or null`

                              Whether this member is offered to the model. Default is per member, per the toolset's documentation. A member whose enabled resolves false is withheld from the served schema.

                          - `find: optional BetaBrowserFindConfig or null`

                            `find`'s config overrides.

                            - `defer_loading: optional boolean or null`

                              Defer loading for this member. Must resolve to the same value on every enabled member of the toolset.

                            - `enabled: optional boolean or null`

                              Whether this member is offered to the model. Default is per member, per the toolset's documentation. A member whose enabled resolves false is withheld from the served schema.

                          - `form_input: optional BetaBrowserFormInputConfig or null`

                            `form_input`'s config overrides.

                            - `defer_loading: optional boolean or null`

                              Defer loading for this member. Must resolve to the same value on every enabled member of the toolset.

                            - `enabled: optional boolean or null`

                              Whether this member is offered to the model. Default is per member, per the toolset's documentation. A member whose enabled resolves false is withheld from the served schema.

                          - `get_page_text: optional BetaBrowserGetPageTextConfig or null`

                            `get_page_text`'s config overrides.

                            - `defer_loading: optional boolean or null`

                              Defer loading for this member. Must resolve to the same value on every enabled member of the toolset.

                            - `enabled: optional boolean or null`

                              Whether this member is offered to the model. Default is per member, per the toolset's documentation. A member whose enabled resolves false is withheld from the served schema.

                          - `hold_key: optional BetaBrowserHoldKeyConfig or null`

                            `hold_key`'s config overrides.

                            - `defer_loading: optional boolean or null`

                              Defer loading for this member. Must resolve to the same value on every enabled member of the toolset.

                            - `enabled: optional boolean or null`

                              Whether this member is offered to the model. Default is per member, per the toolset's documentation. A member whose enabled resolves false is withheld from the served schema.

                          - `hover: optional BetaBrowserHoverConfig or null`

                            `hover`'s config overrides.

                            - `defer_loading: optional boolean or null`

                              Defer loading for this member. Must resolve to the same value on every enabled member of the toolset.

                            - `enabled: optional boolean or null`

                              Whether this member is offered to the model. Default is per member, per the toolset's documentation. A member whose enabled resolves false is withheld from the served schema.

                          - `javascript_exec: optional BetaBrowserJavaScriptExecConfig or null`

                            `javascript_exec`'s config overrides.

                            - `defer_loading: optional boolean or null`

                              Defer loading for this member. Must resolve to the same value on every enabled member of the toolset.

                            - `enabled: optional boolean or null`

                              Whether this member is offered to the model. Default is per member, per the toolset's documentation. A member whose enabled resolves false is withheld from the served schema.

                          - `key: optional BetaBrowserKeyConfig or null`

                            `key`'s config overrides.

                            - `defer_loading: optional boolean or null`

                              Defer loading for this member. Must resolve to the same value on every enabled member of the toolset.

                            - `enabled: optional boolean or null`

                              Whether this member is offered to the model. Default is per member, per the toolset's documentation. A member whose enabled resolves false is withheld from the served schema.

                          - `left_click: optional BetaBrowserLeftClickConfig or null`

                            `left_click`'s config overrides.

                            - `defer_loading: optional boolean or null`

                              Defer loading for this member. Must resolve to the same value on every enabled member of the toolset.

                            - `enabled: optional boolean or null`

                              Whether this member is offered to the model. Default is per member, per the toolset's documentation. A member whose enabled resolves false is withheld from the served schema.

                          - `left_click_drag: optional BetaBrowserLeftClickDragConfig or null`

                            `left_click_drag`'s config overrides.

                            - `defer_loading: optional boolean or null`

                              Defer loading for this member. Must resolve to the same value on every enabled member of the toolset.

                            - `enabled: optional boolean or null`

                              Whether this member is offered to the model. Default is per member, per the toolset's documentation. A member whose enabled resolves false is withheld from the served schema.

                          - `left_mouse_down: optional BetaBrowserLeftMouseDownConfig or null`

                            `left_mouse_down`'s config overrides.

                            - `defer_loading: optional boolean or null`

                              Defer loading for this member. Must resolve to the same value on every enabled member of the toolset.

                            - `enabled: optional boolean or null`

                              Whether this member is offered to the model. Default is per member, per the toolset's documentation. A member whose enabled resolves false is withheld from the served schema.

                          - `left_mouse_up: optional BetaBrowserLeftMouseUpConfig or null`

                            `left_mouse_up`'s config overrides.

                            - `defer_loading: optional boolean or null`

                              Defer loading for this member. Must resolve to the same value on every enabled member of the toolset.

                            - `enabled: optional boolean or null`

                              Whether this member is offered to the model. Default is per member, per the toolset's documentation. A member whose enabled resolves false is withheld from the served schema.

                          - `list_tabs: optional BetaBrowserListTabsConfig or null`

                            `list_tabs`'s config overrides.

                            - `defer_loading: optional boolean or null`

                              Defer loading for this member. Must resolve to the same value on every enabled member of the toolset.

                            - `enabled: optional boolean or null`

                              Whether this member is offered to the model. Default is per member, per the toolset's documentation. A member whose enabled resolves false is withheld from the served schema.

                          - `middle_click: optional BetaBrowserMiddleClickConfig or null`

                            `middle_click`'s config overrides.

                            - `defer_loading: optional boolean or null`

                              Defer loading for this member. Must resolve to the same value on every enabled member of the toolset.

                            - `enabled: optional boolean or null`

                              Whether this member is offered to the model. Default is per member, per the toolset's documentation. A member whose enabled resolves false is withheld from the served schema.

                          - `mouse_move: optional BetaBrowserMouseMoveConfig or null`

                            `mouse_move`'s config overrides.

                            - `defer_loading: optional boolean or null`

                              Defer loading for this member. Must resolve to the same value on every enabled member of the toolset.

                            - `enabled: optional boolean or null`

                              Whether this member is offered to the model. Default is per member, per the toolset's documentation. A member whose enabled resolves false is withheld from the served schema.

                          - `navigate: optional BetaBrowserNavigateConfig or null`

                            `navigate`'s config overrides.

                            - `defer_loading: optional boolean or null`

                              Defer loading for this member. Must resolve to the same value on every enabled member of the toolset.

                            - `enabled: optional boolean or null`

                              Whether this member is offered to the model. Default is per member, per the toolset's documentation. A member whose enabled resolves false is withheld from the served schema.

                          - `new_tab: optional BetaBrowserNewTabConfig or null`

                            `new_tab`'s config overrides.

                            - `defer_loading: optional boolean or null`

                              Defer loading for this member. Must resolve to the same value on every enabled member of the toolset.

                            - `enabled: optional boolean or null`

                              Whether this member is offered to the model. Default is per member, per the toolset's documentation. A member whose enabled resolves false is withheld from the served schema.

                          - `read_console: optional BetaBrowserReadConsoleConfig or null`

                            `read_console`'s config overrides.

                            - `defer_loading: optional boolean or null`

                              Defer loading for this member. Must resolve to the same value on every enabled member of the toolset.

                            - `enabled: optional boolean or null`

                              Whether this member is offered to the model. Default is per member, per the toolset's documentation. A member whose enabled resolves false is withheld from the served schema.

                          - `read_network: optional BetaBrowserReadNetworkConfig or null`

                            `read_network`'s config overrides.

                            - `defer_loading: optional boolean or null`

                              Defer loading for this member. Must resolve to the same value on every enabled member of the toolset.

                            - `enabled: optional boolean or null`

                              Whether this member is offered to the model. Default is per member, per the toolset's documentation. A member whose enabled resolves false is withheld from the served schema.

                          - `read_page: optional BetaBrowserReadPageConfig or null`

                            `read_page`'s config overrides.

                            - `defer_loading: optional boolean or null`

                              Defer loading for this member. Must resolve to the same value on every enabled member of the toolset.

                            - `enabled: optional boolean or null`

                              Whether this member is offered to the model. Default is per member, per the toolset's documentation. A member whose enabled resolves false is withheld from the served schema.

                          - `right_click: optional BetaBrowserRightClickConfig or null`

                            `right_click`'s config overrides.

                            - `defer_loading: optional boolean or null`

                              Defer loading for this member. Must resolve to the same value on every enabled member of the toolset.

                            - `enabled: optional boolean or null`

                              Whether this member is offered to the model. Default is per member, per the toolset's documentation. A member whose enabled resolves false is withheld from the served schema.

                          - `screenshot: optional BetaBrowserScreenshotConfig or null`

                            `screenshot`'s config overrides.

                            - `defer_loading: optional boolean or null`

                              Defer loading for this member. Must resolve to the same value on every enabled member of the toolset.

                            - `enabled: optional boolean or null`

                              Whether this member is offered to the model. Default is per member, per the toolset's documentation. A member whose enabled resolves false is withheld from the served schema.

                          - `scroll: optional BetaBrowserScrollConfig or null`

                            `scroll`'s config overrides.

                            - `defer_loading: optional boolean or null`

                              Defer loading for this member. Must resolve to the same value on every enabled member of the toolset.

                            - `enabled: optional boolean or null`

                              Whether this member is offered to the model. Default is per member, per the toolset's documentation. A member whose enabled resolves false is withheld from the served schema.

                          - `scroll_to: optional BetaBrowserScrollToConfig or null`

                            `scroll_to`'s config overrides.

                            - `defer_loading: optional boolean or null`

                              Defer loading for this member. Must resolve to the same value on every enabled member of the toolset.

                            - `enabled: optional boolean or null`

                              Whether this member is offered to the model. Default is per member, per the toolset's documentation. A member whose enabled resolves false is withheld from the served schema.

                          - `switch_tab: optional BetaBrowserSwitchTabConfig or null`

                            `switch_tab`'s config overrides.

                            - `defer_loading: optional boolean or null`

                              Defer loading for this member. Must resolve to the same value on every enabled member of the toolset.

                            - `enabled: optional boolean or null`

                              Whether this member is offered to the model. Default is per member, per the toolset's documentation. A member whose enabled resolves false is withheld from the served schema.

                          - `triple_click: optional BetaBrowserTripleClickConfig or null`

                            `triple_click`'s config overrides.

                            - `defer_loading: optional boolean or null`

                              Defer loading for this member. Must resolve to the same value on every enabled member of the toolset.

                            - `enabled: optional boolean or null`

                              Whether this member is offered to the model. Default is per member, per the toolset's documentation. A member whose enabled resolves false is withheld from the served schema.

                          - `wait: optional BetaBrowserWaitConfig or null`

                            `wait`'s config overrides.

                            - `defer_loading: optional boolean or null`

                              Defer loading for this member. Must resolve to the same value on every enabled member of the toolset.

                            - `enabled: optional boolean or null`

                              Whether this member is offered to the model. Default is per member, per the toolset's documentation. A member whose enabled resolves false is withheld from the served schema.

                          - `zoom: optional BetaBrowserZoomConfig or null`

                            `zoom`'s config overrides.

                            - `defer_loading: optional boolean or null`

                              Defer loading for this member. Must resolve to the same value on every enabled member of the toolset.

                            - `enabled: optional boolean or null`

                              Whether this member is offered to the model. Default is per member, per the toolset's documentation. A member whose enabled resolves false is withheld from the served schema.

                      - `BetaToolComputerUse20241022 object`

                        - `type: "computer_20241022"`

                        - `display_height_px: number`

                          The height of the display in pixels.

                          minimum: 1

                        - `display_width_px: number`

                          The width of the display in pixels.

                          minimum: 1

                        - `name: "computer"`

                          Name of the tool.

                          This is how the tool will be called by the model and in `tool_use` blocks.

                        - `allowed_callers: optional array of "direct" or "code_execution_20250825" or "code_execution_20260120" or "code_execution_20260521"`

                          - `"direct"`

                          - `"code_execution_20250825"`

                          - `"code_execution_20260120"`

                          - `"code_execution_20260521"`

                        - `cache_control: optional BetaCacheControlEphemeral or null`

                          Create a cache control breakpoint at this content block.

                        - `defer_loading: optional boolean`

                          If true, tool will not be included in initial system prompt. Only loaded when returned via tool_reference from tool search.

                        - `display_number: optional number or null`

                          The X11 display number (e.g. 0, 1) for the display.

                          minimum: 0

                        - `input_examples: optional array of map[unknown]`

                        - `strict: optional boolean`

                          When true, guarantees schema validation on tool names and inputs

                      - `BetaMemoryTool20250818 object`

                        - `type: "memory_20250818"`

                        - `name: "memory"`

                          Name of the tool.

                          This is how the tool will be called by the model and in `tool_use` blocks.

                        - `allowed_callers: optional array of "direct" or "code_execution_20250825" or "code_execution_20260120" or "code_execution_20260521"`

                          - `"direct"`

                          - `"code_execution_20250825"`

                          - `"code_execution_20260120"`

                          - `"code_execution_20260521"`

                        - `cache_control: optional BetaCacheControlEphemeral or null`

                          Create a cache control breakpoint at this content block.

                        - `defer_loading: optional boolean`

                          If true, tool will not be included in initial system prompt. Only loaded when returned via tool_reference from tool search.

                        - `input_examples: optional array of map[unknown]`

                        - `strict: optional boolean`

                          When true, guarantees schema validation on tool names and inputs

                      - `BetaToolComputerUse20250124 object`

                        - `type: "computer_20250124"`

                        - `display_height_px: number`

                          The height of the display in pixels.

                          minimum: 1

                        - `display_width_px: number`

                          The width of the display in pixels.

                          minimum: 1

                        - `name: "computer"`

                          Name of the tool.

                          This is how the tool will be called by the model and in `tool_use` blocks.

                        - `allowed_callers: optional array of "direct" or "code_execution_20250825" or "code_execution_20260120" or "code_execution_20260521"`

                          - `"direct"`

                          - `"code_execution_20250825"`

                          - `"code_execution_20260120"`

                          - `"code_execution_20260521"`

                        - `cache_control: optional BetaCacheControlEphemeral or null`

                          Create a cache control breakpoint at this content block.

                        - `defer_loading: optional boolean`

                          If true, tool will not be included in initial system prompt. Only loaded when returned via tool_reference from tool search.

                        - `display_number: optional number or null`

                          The X11 display number (e.g. 0, 1) for the display.

                          minimum: 0

                        - `input_examples: optional array of map[unknown]`

                        - `strict: optional boolean`

                          When true, guarantees schema validation on tool names and inputs

                      - `BetaToolTextEditor20241022 object`

                        - `type: "text_editor_20241022"`

                        - `name: "str_replace_editor"`

                          Name of the tool.

                          This is how the tool will be called by the model and in `tool_use` blocks.

                        - `allowed_callers: optional array of "direct" or "code_execution_20250825" or "code_execution_20260120" or "code_execution_20260521"`

                          - `"direct"`

                          - `"code_execution_20250825"`

                          - `"code_execution_20260120"`

                          - `"code_execution_20260521"`

                        - `cache_control: optional BetaCacheControlEphemeral or null`

                          Create a cache control breakpoint at this content block.

                        - `defer_loading: optional boolean`

                          If true, tool will not be included in initial system prompt. Only loaded when returned via tool_reference from tool search.

                        - `input_examples: optional array of map[unknown]`

                        - `strict: optional boolean`

                          When true, guarantees schema validation on tool names and inputs

                      - `BetaToolComputerUse20251124 object`

                        - `type: "computer_20251124"`

                        - `display_height_px: number`

                          The height of the display in pixels.

                          minimum: 1

                        - `display_width_px: number`

                          The width of the display in pixels.

                          minimum: 1

                        - `name: "computer"`

                          Name of the tool.

                          This is how the tool will be called by the model and in `tool_use` blocks.

                        - `allowed_callers: optional array of "direct" or "code_execution_20250825" or "code_execution_20260120" or "code_execution_20260521"`

                          - `"direct"`

                          - `"code_execution_20250825"`

                          - `"code_execution_20260120"`

                          - `"code_execution_20260521"`

                        - `cache_control: optional BetaCacheControlEphemeral or null`

                          Create a cache control breakpoint at this content block.

                        - `defer_loading: optional boolean`

                          If true, tool will not be included in initial system prompt. Only loaded when returned via tool_reference from tool search.

                        - `display_number: optional number or null`

                          The X11 display number (e.g. 0, 1) for the display.

                          minimum: 0

                        - `enable_zoom: optional boolean`

                          Whether to enable an action to take a zoomed-in screenshot of the screen.

                        - `input_examples: optional array of map[unknown]`

                        - `strict: optional boolean`

                          When true, guarantees schema validation on tool names and inputs

                      - `BetaComputerToolset20260801 object`

                        The computer toolset: a single `tools[]` entry (carrying no
                        `name`) that declares the computer tool family. The model is
                        served the family's tool with any members disabled via `configs`
                        removed from its schema. Every member is enabled by default, zoom
                        included. The single-tool options `display_number` and
                        `enable_zoom` are not fields of a toolset entry — it carries only
                        `type`, `configs`, and `cache_control`; zoom is controlled
                        via `configs.zoom.enabled`.

                        - `type: "computer_toolset_20260801"`

                        - `cache_control: optional BetaCacheControlEphemeral or null`

                          Create a cache control breakpoint at this content block.

                        - `configs: optional BetaComputerToolsetConfigs or null`

                          Sparse per-member overrides, keyed by member name. Absent, null, and {} are equivalent; a member's defaults apply wherever its key is absent.

                          - `type: optional BetaComputerTypeConfig or null`

                            `type`'s config overrides.

                            - `defer_loading: optional boolean or null`

                              Defer loading for this member. Must resolve to the same value on every enabled member of the toolset.

                            - `enabled: optional boolean or null`

                              Whether this member is offered to the model. Default is per member, per the toolset's documentation. A member whose enabled resolves false is withheld from the served schema.

                          - `cursor_position: optional BetaComputerCursorPositionConfig or null`

                            `cursor_position`'s config overrides.

                            - `defer_loading: optional boolean or null`

                              Defer loading for this member. Must resolve to the same value on every enabled member of the toolset.

                            - `enabled: optional boolean or null`

                              Whether this member is offered to the model. Default is per member, per the toolset's documentation. A member whose enabled resolves false is withheld from the served schema.

                          - `double_click: optional BetaComputerDoubleClickConfig or null`

                            `double_click`'s config overrides.

                            - `defer_loading: optional boolean or null`

                              Defer loading for this member. Must resolve to the same value on every enabled member of the toolset.

                            - `enabled: optional boolean or null`

                              Whether this member is offered to the model. Default is per member, per the toolset's documentation. A member whose enabled resolves false is withheld from the served schema.

                          - `hold_key: optional BetaComputerHoldKeyConfig or null`

                            `hold_key`'s config overrides.

                            - `defer_loading: optional boolean or null`

                              Defer loading for this member. Must resolve to the same value on every enabled member of the toolset.

                            - `enabled: optional boolean or null`

                              Whether this member is offered to the model. Default is per member, per the toolset's documentation. A member whose enabled resolves false is withheld from the served schema.

                          - `key: optional BetaComputerKeyConfig or null`

                            `key`'s config overrides.

                            - `defer_loading: optional boolean or null`

                              Defer loading for this member. Must resolve to the same value on every enabled member of the toolset.

                            - `enabled: optional boolean or null`

                              Whether this member is offered to the model. Default is per member, per the toolset's documentation. A member whose enabled resolves false is withheld from the served schema.

                          - `left_click: optional BetaComputerLeftClickConfig or null`

                            `left_click`'s config overrides.

                            - `defer_loading: optional boolean or null`

                              Defer loading for this member. Must resolve to the same value on every enabled member of the toolset.

                            - `enabled: optional boolean or null`

                              Whether this member is offered to the model. Default is per member, per the toolset's documentation. A member whose enabled resolves false is withheld from the served schema.

                          - `left_click_drag: optional BetaComputerLeftClickDragConfig or null`

                            `left_click_drag`'s config overrides.

                            - `defer_loading: optional boolean or null`

                              Defer loading for this member. Must resolve to the same value on every enabled member of the toolset.

                            - `enabled: optional boolean or null`

                              Whether this member is offered to the model. Default is per member, per the toolset's documentation. A member whose enabled resolves false is withheld from the served schema.

                          - `left_mouse_down: optional BetaComputerLeftMouseDownConfig or null`

                            `left_mouse_down`'s config overrides.

                            - `defer_loading: optional boolean or null`

                              Defer loading for this member. Must resolve to the same value on every enabled member of the toolset.

                            - `enabled: optional boolean or null`

                              Whether this member is offered to the model. Default is per member, per the toolset's documentation. A member whose enabled resolves false is withheld from the served schema.

                          - `left_mouse_up: optional BetaComputerLeftMouseUpConfig or null`

                            `left_mouse_up`'s config overrides.

                            - `defer_loading: optional boolean or null`

                              Defer loading for this member. Must resolve to the same value on every enabled member of the toolset.

                            - `enabled: optional boolean or null`

                              Whether this member is offered to the model. Default is per member, per the toolset's documentation. A member whose enabled resolves false is withheld from the served schema.

                          - `middle_click: optional BetaComputerMiddleClickConfig or null`

                            `middle_click`'s config overrides.

                            - `defer_loading: optional boolean or null`

                              Defer loading for this member. Must resolve to the same value on every enabled member of the toolset.

                            - `enabled: optional boolean or null`

                              Whether this member is offered to the model. Default is per member, per the toolset's documentation. A member whose enabled resolves false is withheld from the served schema.

                          - `mouse_move: optional BetaComputerMouseMoveConfig or null`

                            `mouse_move`'s config overrides.

                            - `defer_loading: optional boolean or null`

                              Defer loading for this member. Must resolve to the same value on every enabled member of the toolset.

                            - `enabled: optional boolean or null`

                              Whether this member is offered to the model. Default is per member, per the toolset's documentation. A member whose enabled resolves false is withheld from the served schema.

                          - `right_click: optional BetaComputerRightClickConfig or null`

                            `right_click`'s config overrides.

                            - `defer_loading: optional boolean or null`

                              Defer loading for this member. Must resolve to the same value on every enabled member of the toolset.

                            - `enabled: optional boolean or null`

                              Whether this member is offered to the model. Default is per member, per the toolset's documentation. A member whose enabled resolves false is withheld from the served schema.

                          - `screenshot: optional BetaComputerScreenshotConfig or null`

                            `screenshot`'s config overrides.

                            - `defer_loading: optional boolean or null`

                              Defer loading for this member. Must resolve to the same value on every enabled member of the toolset.

                            - `enabled: optional boolean or null`

                              Whether this member is offered to the model. Default is per member, per the toolset's documentation. A member whose enabled resolves false is withheld from the served schema.

                          - `scroll: optional BetaComputerScrollConfig or null`

                            `scroll`'s config overrides.

                            - `defer_loading: optional boolean or null`

                              Defer loading for this member. Must resolve to the same value on every enabled member of the toolset.

                            - `enabled: optional boolean or null`

                              Whether this member is offered to the model. Default is per member, per the toolset's documentation. A member whose enabled resolves false is withheld from the served schema.

                          - `triple_click: optional BetaComputerTripleClickConfig or null`

                            `triple_click`'s config overrides.

                            - `defer_loading: optional boolean or null`

                              Defer loading for this member. Must resolve to the same value on every enabled member of the toolset.

                            - `enabled: optional boolean or null`

                              Whether this member is offered to the model. Default is per member, per the toolset's documentation. A member whose enabled resolves false is withheld from the served schema.

                          - `wait: optional BetaComputerWaitConfig or null`

                            `wait`'s config overrides.

                            - `defer_loading: optional boolean or null`

                              Defer loading for this member. Must resolve to the same value on every enabled member of the toolset.

                            - `enabled: optional boolean or null`

                              Whether this member is offered to the model. Default is per member, per the toolset's documentation. A member whose enabled resolves false is withheld from the served schema.

                          - `zoom: optional BetaComputerZoomConfig or null`

                            `zoom`'s config overrides.

                            - `defer_loading: optional boolean or null`

                              Defer loading for this member. Must resolve to the same value on every enabled member of the toolset.

                            - `enabled: optional boolean or null`

                              Whether this member is offered to the model. Default is per member, per the toolset's documentation. A member whose enabled resolves false is withheld from the served schema.

                      - `BetaToolTextEditor20250124 object`

                        - `type: "text_editor_20250124"`

                        - `name: "str_replace_editor"`

                          Name of the tool.

                          This is how the tool will be called by the model and in `tool_use` blocks.

                        - `allowed_callers: optional array of "direct" or "code_execution_20250825" or "code_execution_20260120" or "code_execution_20260521"`

                          - `"direct"`

                          - `"code_execution_20250825"`

                          - `"code_execution_20260120"`

                          - `"code_execution_20260521"`

                        - `cache_control: optional BetaCacheControlEphemeral or null`

                          Create a cache control breakpoint at this content block.

                        - `defer_loading: optional boolean`

                          If true, tool will not be included in initial system prompt. Only loaded when returned via tool_reference from tool search.

                        - `input_examples: optional array of map[unknown]`

                        - `strict: optional boolean`

                          When true, guarantees schema validation on tool names and inputs

                      - `BetaToolTextEditor20250429 object`

                        - `type: "text_editor_20250429"`

                        - `name: "str_replace_based_edit_tool"`

                          Name of the tool.

                          This is how the tool will be called by the model and in `tool_use` blocks.

                        - `allowed_callers: optional array of "direct" or "code_execution_20250825" or "code_execution_20260120" or "code_execution_20260521"`

                          - `"direct"`

                          - `"code_execution_20250825"`

                          - `"code_execution_20260120"`

                          - `"code_execution_20260521"`

                        - `cache_control: optional BetaCacheControlEphemeral or null`

                          Create a cache control breakpoint at this content block.

                        - `defer_loading: optional boolean`

                          If true, tool will not be included in initial system prompt. Only loaded when returned via tool_reference from tool search.

                        - `input_examples: optional array of map[unknown]`

                        - `strict: optional boolean`

                          When true, guarantees schema validation on tool names and inputs

                      - `BetaToolTextEditor20250728 object`

                        - `type: "text_editor_20250728"`

                        - `name: "str_replace_based_edit_tool"`

                          Name of the tool.

                          This is how the tool will be called by the model and in `tool_use` blocks.

                        - `allowed_callers: optional array of "direct" or "code_execution_20250825" or "code_execution_20260120" or "code_execution_20260521"`

                          - `"direct"`

                          - `"code_execution_20250825"`

                          - `"code_execution_20260120"`

                          - `"code_execution_20260521"`

                        - `cache_control: optional BetaCacheControlEphemeral or null`

                          Create a cache control breakpoint at this content block.

                        - `defer_loading: optional boolean`

                          If true, tool will not be included in initial system prompt. Only loaded when returned via tool_reference from tool search.

                        - `input_examples: optional array of map[unknown]`

                        - `max_characters: optional number or null`

                          Maximum number of characters to display when viewing a file. If not specified, defaults to displaying the full file.

                          minimum: 1

                        - `strict: optional boolean`

                          When true, guarantees schema validation on tool names and inputs

                      - `BetaWebSearchTool20250305 object`

                        - `type: "web_search_20250305"`

                        - `name: "web_search"`

                          Name of the tool.

                          This is how the tool will be called by the model and in `tool_use` blocks.

                        - `allowed_callers: optional array of "direct" or "code_execution_20250825" or "code_execution_20260120" or "code_execution_20260521"`

                          - `"direct"`

                          - `"code_execution_20250825"`

                          - `"code_execution_20260120"`

                          - `"code_execution_20260521"`

                        - `allowed_domains: optional array of string or null`

                          If provided, only these domains will be included in results. Cannot be used alongside `blocked_domains`.

                        - `blocked_domains: optional array of string or null`

                          If provided, these domains will never appear in results. Cannot be used alongside `allowed_domains`.

                        - `cache_control: optional BetaCacheControlEphemeral or null`

                          Create a cache control breakpoint at this content block.

                        - `defer_loading: optional boolean`

                          If true, tool will not be included in initial system prompt. Only loaded when returned via tool_reference from tool search.

                        - `max_uses: optional number or null`

                          Maximum number of times the tool can be used in the API request.

                          minimum: 1

                        - `strict: optional boolean`

                          When true, guarantees schema validation on tool names and inputs

                        - `user_location: optional BetaUserLocation or null`

                          Parameters for the user's location. Used to provide more relevant search results.

                          - `type: "approximate"`

                          - `city: optional string or null`

                            The city of the user.

                            minLength: 1, maxLength: 255

                          - `country: optional string or null`

                            The two letter [ISO country code](https://en.wikipedia.org/wiki/ISO_3166-1_alpha-2) of the user.

                            minLength: 2, maxLength: 2

                          - `region: optional string or null`

                            The region of the user.

                            minLength: 1, maxLength: 255

                          - `timezone: optional string or null`

                            The [IANA timezone](https://nodatime.org/TimeZones) of the user.

                            minLength: 1, maxLength: 255

                      - `BetaWebFetchTool20250910 object`

                        - `type: "web_fetch_20250910"`

                        - `name: "web_fetch"`

                          Name of the tool.

                          This is how the tool will be called by the model and in `tool_use` blocks.

                        - `allowed_callers: optional array of "direct" or "code_execution_20250825" or "code_execution_20260120" or "code_execution_20260521"`

                          - `"direct"`

                          - `"code_execution_20250825"`

                          - `"code_execution_20260120"`

                          - `"code_execution_20260521"`

                        - `allowed_domains: optional array of string or null`

                          List of domains to allow fetching from

                        - `blocked_domains: optional array of string or null`

                          List of domains to block fetching from

                        - `cache_control: optional BetaCacheControlEphemeral or null`

                          Create a cache control breakpoint at this content block.

                        - `citations: optional BetaCitationsConfigParam or null`

                          Citations configuration for fetched documents. Citations are disabled by default.

                          - `enabled: optional boolean`

                        - `defer_loading: optional boolean`

                          If true, tool will not be included in initial system prompt. Only loaded when returned via tool_reference from tool search.

                        - `max_content_tokens: optional number or null`

                          Maximum number of tokens used by including web page text content in the context. The limit is approximate and does not apply to binary content such as PDFs.

                          minimum: 1

                        - `max_uses: optional number or null`

                          Maximum number of times the tool can be used in the API request.

                          minimum: 1

                        - `strict: optional boolean`

                          When true, guarantees schema validation on tool names and inputs

                        - `url_sources: optional BetaWebFetchURLSources or null`

                          Which sources contribute to the set of URLs the tool may fetch. Omitted means every source.

                          - `client_tool_results: optional BetaWebFetchURLSourceAll or BetaWebFetchURLSourceNone or BetaWebFetchURLSourceOnly or BetaWebFetchURLSourceExcept`

                            Which client tools' results contribute fetchable URLs: "all", "none", or an only or except list of client tool names from tools[].

                            - `BetaWebFetchURLSourceAll object`

                              The `url_sources` variant under which a source contributes in
                              full: every result of the tool filter's source, or all user input.

                              - `type: "all"`

                            - `BetaWebFetchURLSourceNone object`

                              The `url_sources` variant under which a source contributes nothing:
                              no result of the tool filter's source, or no user input.

                              - `type: "none"`

                            - `BetaWebFetchURLSourceOnly object`

                              The tool filter variant under which only the named tools' results
                              contribute.

                              - `type: "only"`

                              - `tools: array of BetaWebFetchURLSourceToolReference`

                                - `type: "tool_reference"`

                                - `name: string`

                            - `BetaWebFetchURLSourceExcept object`

                              The tool filter variant under which every result but the named
                              tools' contributes.

                              - `type: "except"`

                              - `tools: array of BetaWebFetchURLSourceToolReference`

                                - `type: "tool_reference"`

                                - `name: string`

                          - `server_tool_results: optional BetaWebFetchURLSourceAll or BetaWebFetchURLSourceNone or BetaWebFetchURLSourceOnly or BetaWebFetchURLSourceExcept`

                            Which server tools' results contribute fetchable URLs: "all", "none", or an only or except list of server tool names from tools[]; only web_search and web_fetch results ever contribute.

                            - `BetaWebFetchURLSourceAll object`

                              The `url_sources` variant under which a source contributes in
                              full: every result of the tool filter's source, or all user input.

                            - `BetaWebFetchURLSourceNone object`

                              The `url_sources` variant under which a source contributes nothing:
                              no result of the tool filter's source, or no user input.

                            - `BetaWebFetchURLSourceOnly object`

                              The tool filter variant under which only the named tools' results
                              contribute.

                            - `BetaWebFetchURLSourceExcept object`

                              The tool filter variant under which every result but the named
                              tools' contributes.

                          - `user_input: optional BetaWebFetchURLSourceAll or BetaWebFetchURLSourceNone`

                            Whether URLs in user messages are fetchable: "all" or "none".

                            - `BetaWebFetchURLSourceAll object`

                              The `url_sources` variant under which a source contributes in
                              full: every result of the tool filter's source, or all user input.

                            - `BetaWebFetchURLSourceNone object`

                              The `url_sources` variant under which a source contributes nothing:
                              no result of the tool filter's source, or no user input.

                      - `BetaWebSearchTool20260209 object`

                        - `type: "web_search_20260209"`

                        - `name: "web_search"`

                          Name of the tool.

                          This is how the tool will be called by the model and in `tool_use` blocks.

                        - `allowed_callers: optional array of "direct" or "code_execution_20250825" or "code_execution_20260120" or "code_execution_20260521"`

                          - `"direct"`

                          - `"code_execution_20250825"`

                          - `"code_execution_20260120"`

                          - `"code_execution_20260521"`

                        - `allowed_domains: optional array of string or null`

                          If provided, only these domains will be included in results. Cannot be used alongside `blocked_domains`.

                        - `blocked_domains: optional array of string or null`

                          If provided, these domains will never appear in results. Cannot be used alongside `allowed_domains`.

                        - `cache_control: optional BetaCacheControlEphemeral or null`

                          Create a cache control breakpoint at this content block.

                        - `defer_loading: optional boolean`

                          If true, tool will not be included in initial system prompt. Only loaded when returned via tool_reference from tool search.

                        - `max_uses: optional number or null`

                          Maximum number of times the tool can be used in the API request.

                          minimum: 1

                        - `strict: optional boolean`

                          When true, guarantees schema validation on tool names and inputs

                        - `user_location: optional BetaUserLocation or null`

                          Parameters for the user's location. Used to provide more relevant search results.

                      - `BetaWebFetchTool20260209 object`

                        - `type: "web_fetch_20260209"`

                        - `name: "web_fetch"`

                          Name of the tool.

                          This is how the tool will be called by the model and in `tool_use` blocks.

                        - `allowed_callers: optional array of "direct" or "code_execution_20250825" or "code_execution_20260120" or "code_execution_20260521"`

                          - `"direct"`

                          - `"code_execution_20250825"`

                          - `"code_execution_20260120"`

                          - `"code_execution_20260521"`

                        - `allowed_domains: optional array of string or null`

                          List of domains to allow fetching from

                        - `blocked_domains: optional array of string or null`

                          List of domains to block fetching from

                        - `cache_control: optional BetaCacheControlEphemeral or null`

                          Create a cache control breakpoint at this content block.

                        - `citations: optional BetaCitationsConfigParam or null`

                          Citations configuration for fetched documents. Citations are disabled by default.

                        - `defer_loading: optional boolean`

                          If true, tool will not be included in initial system prompt. Only loaded when returned via tool_reference from tool search.

                        - `max_content_tokens: optional number or null`

                          Maximum number of tokens used by including web page text content in the context. The limit is approximate and does not apply to binary content such as PDFs.

                          minimum: 1

                        - `max_uses: optional number or null`

                          Maximum number of times the tool can be used in the API request.

                          minimum: 1

                        - `strict: optional boolean`

                          When true, guarantees schema validation on tool names and inputs

                        - `url_sources: optional BetaWebFetchURLSources or null`

                          Which sources contribute to the set of URLs the tool may fetch. Omitted means every source.

                      - `BetaWebFetchTool20260309 object`

                        Web fetch tool with use_cache parameter for bypassing cached content.

                        - `type: "web_fetch_20260309"`

                        - `name: "web_fetch"`

                          Name of the tool.

                          This is how the tool will be called by the model and in `tool_use` blocks.

                        - `allowed_callers: optional array of "direct" or "code_execution_20250825" or "code_execution_20260120" or "code_execution_20260521"`

                          - `"direct"`

                          - `"code_execution_20250825"`

                          - `"code_execution_20260120"`

                          - `"code_execution_20260521"`

                        - `allowed_domains: optional array of string or null`

                          List of domains to allow fetching from

                        - `blocked_domains: optional array of string or null`

                          List of domains to block fetching from

                        - `cache_control: optional BetaCacheControlEphemeral or null`

                          Create a cache control breakpoint at this content block.

                        - `citations: optional BetaCitationsConfigParam or null`

                          Citations configuration for fetched documents. Citations are disabled by default.

                        - `defer_loading: optional boolean`

                          If true, tool will not be included in initial system prompt. Only loaded when returned via tool_reference from tool search.

                        - `max_content_tokens: optional number or null`

                          Maximum number of tokens used by including web page text content in the context. The limit is approximate and does not apply to binary content such as PDFs.

                          minimum: 1

                        - `max_uses: optional number or null`

                          Maximum number of times the tool can be used in the API request.

                          minimum: 1

                        - `strict: optional boolean`

                          When true, guarantees schema validation on tool names and inputs

                        - `url_sources: optional BetaWebFetchURLSources or null`

                          Which sources contribute to the set of URLs the tool may fetch. Omitted means every source.

                        - `use_cache: optional boolean`

                          Whether to use cached content. Set to false to bypass the cache and fetch fresh content. Only set to false when the user explicitly requests fresh content or when fetching rapidly-changing sources.

                      - `BetaWebSearchTool20260318 object`

                        - `type: "web_search_20260318"`

                        - `name: "web_search"`

                          Name of the tool.

                          This is how the tool will be called by the model and in `tool_use` blocks.

                        - `allowed_callers: optional array of "direct" or "code_execution_20250825" or "code_execution_20260120" or "code_execution_20260521"`

                          - `"direct"`

                          - `"code_execution_20250825"`

                          - `"code_execution_20260120"`

                          - `"code_execution_20260521"`

                        - `allowed_domains: optional array of string or null`

                          If provided, only these domains will be included in results. Cannot be used alongside `blocked_domains`.

                        - `blocked_domains: optional array of string or null`

                          If provided, these domains will never appear in results. Cannot be used alongside `allowed_domains`.

                        - `cache_control: optional BetaCacheControlEphemeral or null`

                          Create a cache control breakpoint at this content block.

                        - `defer_loading: optional boolean`

                          If true, tool will not be included in initial system prompt. Only loaded when returned via tool_reference from tool search.

                        - `max_uses: optional number or null`

                          Maximum number of times the tool can be used in the API request.

                          minimum: 1

                        - `response_inclusion: optional "full" or "excluded"`

                          How this tool's result blocks appear in the API response when the result was consumed by a completed code_execution call in the same turn. 'full' returns the complete content (default). 'excluded' drops the nested server_tool_use and result block pair entirely. Results from direct calls, or from code_execution calls that paused before completing, are always returned in full so they can be sent back on the next turn.

                          - `"full"`

                          - `"excluded"`

                        - `strict: optional boolean`

                          When true, guarantees schema validation on tool names and inputs

                        - `user_location: optional BetaUserLocation or null`

                          Parameters for the user's location. Used to provide more relevant search results.

                      - `BetaWebFetchTool20260318 object`

                        - `type: "web_fetch_20260318"`

                        - `name: "web_fetch"`

                          Name of the tool.

                          This is how the tool will be called by the model and in `tool_use` blocks.

                        - `allowed_callers: optional array of "direct" or "code_execution_20250825" or "code_execution_20260120" or "code_execution_20260521"`

                          - `"direct"`

                          - `"code_execution_20250825"`

                          - `"code_execution_20260120"`

                          - `"code_execution_20260521"`

                        - `allowed_domains: optional array of string or null`

                          List of domains to allow fetching from

                        - `blocked_domains: optional array of string or null`

                          List of domains to block fetching from

                        - `cache_control: optional BetaCacheControlEphemeral or null`

                          Create a cache control breakpoint at this content block.

                        - `citations: optional BetaCitationsConfigParam or null`

                          Citations configuration for fetched documents. Citations are disabled by default.

                        - `defer_loading: optional boolean`

                          If true, tool will not be included in initial system prompt. Only loaded when returned via tool_reference from tool search.

                        - `max_content_tokens: optional number or null`

                          Maximum number of tokens used by including web page text content in the context. The limit is approximate and does not apply to binary content such as PDFs.

                          minimum: 1

                        - `max_uses: optional number or null`

                          Maximum number of times the tool can be used in the API request.

                          minimum: 1

                        - `response_inclusion: optional "full" or "excluded"`

                          How this tool's result blocks appear in the API response when the result was consumed by a completed code_execution call in the same turn. 'full' returns the complete content (default). 'excluded' drops the nested server_tool_use and result block pair entirely. Results from direct calls, or from code_execution calls that paused before completing, are always returned in full so they can be sent back on the next turn.

                          - `"full"`

                          - `"excluded"`

                        - `strict: optional boolean`

                          When true, guarantees schema validation on tool names and inputs

                        - `url_sources: optional BetaWebFetchURLSources or null`

                          Which sources contribute to the set of URLs the tool may fetch. Omitted means every source.

                        - `use_cache: optional boolean`

                          Whether to use cached content. Set to false to bypass the cache and fetch fresh content. Only set to false when the user explicitly requests fresh content or when fetching rapidly-changing sources.

                      - `BetaAdvisorTool20260301 object`

                        - `type: "advisor_20260301"`

                        - `model: Model`

                          The model that will complete your prompt.

                          See [models](https://docs.anthropic.com/en/docs/models-overview) for additional details and options.

                          - `"claude-opus-5-6"`

                            Powerful intelligence for coding, knowledge work, and long-running agents

                          - `"claude-sonnet-5-6"`

                            Efficient model for coding and agents

                          - `"claude-fable-5-2"`

                            Built for the most ambitious work in coding, enterprise workflows, and the sciences

                          - `"claude-mythos-5-2"`

                            Built for the most demanding cybersecurity and life sciences research, available through verification programs

                          - `"claude-haiku-5-5"`

                            Fastest model for high-volume, real-time tasks

                          - `"claude-sonnet-5-5"`

                            Efficient model for coding and agents

                          - `"claude-fable-5-1"`

                            Frontier intelligence for ambitious tasks across coding, scientific discovery, and enterprise workflows

                          - `"claude-opus-5-5"`

                            Powerful intelligence for coding, knowledge work, and long-running agents

                          - `"claude-mythos-5-1"`

                            Our most capable model for cybersecurity and biology research, available through trusted access programs

                          - `"claude-sonnet-5"`

                            Efficient model for coding and agents

                          - `"claude-fable-5"`

                            Next generation of intelligence for the hardest knowledge work and coding problems

                          - `"claude-mythos-5"`

                            Most capable model for cybersecurity and biology research

                          - `"claude-opus-5"`

                            Powerful intelligence for long-running agents and coding

                          - `"claude-opus-4-8"`

                            Powerful intelligence for long-running agents and coding

                          - `"claude-opus-4-7"`

                            Powerful intelligence for long-running agents and coding

                          - `"claude-opus-4-6"`

                            Powerful intelligence for long-running agents and coding

                          - `"claude-sonnet-4-6"`

                            Best combination of speed and intelligence

                          - `"claude-haiku-4-5"`

                          - `"claude-haiku-4-5-20251001"`

                          - `"claude-opus-4-5"`

                            **Deprecated**: Will reach end-of-life on January 22, 2027. Please migrate to claude-opus-5-5. Visit https://docs.anthropic.com/en/docs/resources/model-deprecations for more information.

                            Powerful intelligence for long-running agents and coding

                          - `"claude-opus-4-5-20251101"`

                            **Deprecated**: Will reach end-of-life on January 22, 2027. Please migrate to claude-opus-5-5. Visit https://docs.anthropic.com/en/docs/resources/model-deprecations for more information.

                            Powerful intelligence for long-running agents and coding

                          - `string`

                        - `name: "advisor"`

                          Name of the tool.

                          This is how the tool will be called by the model and in `tool_use` blocks.

                        - `allowed_callers: optional array of "direct" or "code_execution_20250825" or "code_execution_20260120" or "code_execution_20260521"`

                          - `"direct"`

                          - `"code_execution_20250825"`

                          - `"code_execution_20260120"`

                          - `"code_execution_20260521"`

                        - `cache_control: optional BetaCacheControlEphemeral or null`

                          Create a cache control breakpoint at this content block.

                        - `caching: optional BetaCacheControlEphemeral or null`

                          Caching for the advisor's own prompt. When set, each advisor call writes a cache entry at the given TTL so subsequent calls in the same conversation read the stable prefix. When omitted, the advisor prompt is not cached.

                        - `defer_loading: optional boolean`

                          If true, tool will not be included in initial system prompt. Only loaded when returned via tool_reference from tool search.

                        - `max_tokens: optional number or null`

                          Bounds the advisor's total output (thinking + text) per call. When the advisor hits this cap, the returned advisor_result or advisor_redacted_result block carries stop_reason='max_tokens', and a truncation note is appended to the advice text the worker model sees (inside the encrypted blob in redacted mode). When set, the API also passes the advisor its remaining-token budget, so the advisor shapes its output toward the cap. When omitted, the advisor model's default output cap applies and the API doesn't pass a budget.

                          minimum: 1024

                        - `max_uses: optional number or null`

                          Maximum number of times the tool can be used in the API request.

                          minimum: 1

                        - `strict: optional boolean`

                          When true, guarantees schema validation on tool names and inputs

                      - `BetaToolSearchToolBM25_20251119 object`

                        - `type: "tool_search_tool_bm25_20251119" or "tool_search_tool_bm25"`

                          - `"tool_search_tool_bm25_20251119"`

                          - `"tool_search_tool_bm25"`

                        - `name: "tool_search_tool_bm25"`

                          Name of the tool.

                          This is how the tool will be called by the model and in `tool_use` blocks.

                        - `allowed_callers: optional array of "direct" or "code_execution_20250825" or "code_execution_20260120" or "code_execution_20260521"`

                          - `"direct"`

                          - `"code_execution_20250825"`

                          - `"code_execution_20260120"`

                          - `"code_execution_20260521"`

                        - `cache_control: optional BetaCacheControlEphemeral or null`

                          Create a cache control breakpoint at this content block.

                        - `defer_loading: optional boolean`

                          If true, tool will not be included in initial system prompt. Only loaded when returned via tool_reference from tool search.

                        - `strict: optional boolean`

                          When true, guarantees schema validation on tool names and inputs

                      - `BetaToolSearchToolRegex20251119 object`

                        - `type: "tool_search_tool_regex_20251119" or "tool_search_tool_regex"`

                          - `"tool_search_tool_regex_20251119"`

                          - `"tool_search_tool_regex"`

                        - `name: "tool_search_tool_regex"`

                          Name of the tool.

                          This is how the tool will be called by the model and in `tool_use` blocks.

                        - `allowed_callers: optional array of "direct" or "code_execution_20250825" or "code_execution_20260120" or "code_execution_20260521"`

                          - `"direct"`

                          - `"code_execution_20250825"`

                          - `"code_execution_20260120"`

                          - `"code_execution_20260521"`

                        - `cache_control: optional BetaCacheControlEphemeral or null`

                          Create a cache control breakpoint at this content block.

                        - `defer_loading: optional boolean`

                          If true, tool will not be included in initial system prompt. Only loaded when returned via tool_reference from tool search.

                        - `strict: optional boolean`

                          When true, guarantees schema validation on tool names and inputs

                      - `BetaMCPToolset object`

                        Configuration for a group of tools from an MCP server.

                        Allows configuring enabled status and defer_loading for all tools
                        from an MCP server, with optional per-tool overrides.

                        - `type: "mcp_toolset"`

                        - `mcp_server_name: string`

                          Name of the MCP server to configure tools for

                          minLength: 1, maxLength: 255

                        - `cache_control: optional BetaCacheControlEphemeral or null`

                          Create a cache control breakpoint at this content block.

                        - `configs: optional map[BetaMCPToolConfig] or null`

                          Configuration overrides for specific tools, keyed by tool name

                          - `defer_loading: optional boolean`

                          - `enabled: optional boolean`

                        - `default_config: optional BetaMCPToolDefaultConfig`

                          Default configuration applied to all tools from this server

                          - `defer_loading: optional boolean`

                          - `enabled: optional boolean`

                        - `tools: optional array of BetaMCPToolParam or null`

                          The server's tool listing, pinned: when present, the server is not asked for its tools before sampling and exactly these entries, with `default_config` and `configs` applied, are the toolset's tools. Copy it from the `mcp_tool_listing` block of an earlier response.

                          - `input_schema: map[unknown]`

                            The tool's input schema as the MCP server lists it, verbatim.

                          - `name: string`

                            The tool's name as the MCP server lists it (not prefixed with the server name).

                            minLength: 1

                          - `description: optional string or null`

                            The tool's description as the MCP server lists it.

                      - `BetaWaitTool20261101 object`

                        The tool that the model calls when it has nothing to do until a running
                        tool call has a result.

                        Declare it from the first request of a conversation, so that `tools` does not
                        change midway. A request must declare it once `messages` holds a `tool_result`
                        whose `status` is `running`, or a later result for the same call.

                        The API does not wait. After a `wait` call, send your next request when a
                        result is ready, or when any `timeout_seconds` in the `wait` call's input or
                        your `max_wait_seconds` has passed. In that request, answer the `wait` call
                        with a `tool_result` of its own, and send each ready result as a `tool_result`
                        with the `tool_use_id` of the call that it belongs to.

                        - `type: "wait_20261101"`

                        - `name: "wait"`

                          Name of the tool.

                          This is how the tool will be called by the model and in `tool_use` blocks.

                        - `cache_control: optional BetaCacheControlEphemeral or null`

                          Create a cache control breakpoint at this content block.

                        - `max_wait_seconds: optional number`

                          The longest that one wait may last, in seconds. The model is told this limit. The API does not enforce it, so your code must end the wait.

                          minimum: 1, maximum: 86400

              - `BetaResponseToolRemovalBlock object`

                An entry of a `compaction` block's `tool_changes`: a tool of the
                request's `tools` (or an MCP tool or toolset) that the compacted range
                withdrew. Send it back unchanged.

                - `type: "tool_removal"`

                  default: tool_removal

                - `tool: BetaResponseToolChangeToolReference or BetaResponseToolChangeMCPToolReference or BetaResponseToolChangeMCPToolsetReference`

                  A reference to the withdrawn `tools` entry, MCP tool or MCP toolset.

                  - `BetaResponseToolChangeToolReference object`

                    Reference to a single tool, by the name the model uses to call it, as
                    a `compaction` block's `tool_changes` entry reports it: a tool
                    declared in `tools` or defined by an earlier `tool_addition` block.
                    Send it back unchanged with the block.

                  - `BetaResponseToolChangeMCPToolReference object`

                    Reference to a single MCP tool, by its server and its name on that
                    server, as a `compaction` block's `tool_changes` entry reports it.
                    Send it back unchanged with the block.

                  - `BetaResponseToolChangeMCPToolsetReference object`

                    Reference to every tool in the named MCP server's toolset, as a
                    `compaction` block's `tool_changes` entry reports it. Send it back
                    unchanged with the block.

          - `BetaFallbackBlock object`

            Marks the point in `content` where one model's output gives way to the next.

            One block appears per hop where a preceding model actually ran this turn and
            declined. A turn where no preceding model ran and declined has no such
            boundary and carries no block — the signal for whether a fallback model
            served the response is the presence of a `fallback_message` entry in
            `usage.iterations`, not this block.

            The block is treated like a server-tool content block for streaming: it
            arrives via the standard `content_block_start` / `content_block_stop`
            pair and carries no deltas.

            - `type: "fallback"`

              default: fallback

            - `from: BetaFallbackInfo`

              The model whose output ends at this point — the model that declined at this hop. When the declining hop is the requested model, its `model` echoes the top-level `model` string the caller sent (alias or canonical); when the declining hop is a fallback model, its `model` is that model's canonical id.

              - `model: Model`

                The model that will complete your prompt.

                See [models](https://docs.anthropic.com/en/docs/models-overview) for additional details and options.

            - `to: BetaFallbackInfo`

              The fallback model producing the content that follows this block. Its `model` is always the canonical id.

            - `trigger: BetaFallbackRefusalTrigger`

              What caused the `from` model to hand over at this hop.

              - `type: "refusal"`

                default: refusal

              - `category: "cyber" or "bio" or "frontier_llm" or 3 more or null`

                The policy category that triggered the `from` model's refusal at this hop. `null` when the refusal doesn't map to a named category. Same vocabulary as `stop_details.category`.

                - `"cyber"`

                  The request could enable cyber harm, such as malware or exploit development. Benign cybersecurity work can also trigger this category.

                - `"bio"`

                  The request could enable biological harm, such as dangerous lab methods. Beneficial life sciences work can also trigger this category.

                - `"frontier_llm"`

                  The request may involve work that could speed up frontier AI development. Adjacent AI research work can also trigger this category.

                - `"reasoning_extraction"`

                  The request asks the model to reproduce its internal reasoning in the response text. To get reasoning in a structured form instead, use [adaptive thinking](https://platform.claude.com/docs/en/build-with-claude/adaptive-thinking?sdk=http).

                - `"general_harms"`

                  The request could be related to an area that was determined as harmful. Benign work might sometimes trigger this category.

                - `"cryptanalysis"`

                  The request could help with research aimed at breaking widely used cryptography deployed in real-world systems, including legacy or deprecated schemes, or at solving the math problems that this cryptography relies on. Benign math and cybersecurity work can also trigger this category.

          - `BetaMCPToolListingBlock object`

            The tool listing the server fetched from an MCP server while producing
            this response. Send the assistant message back unchanged, this block
            included, so later requests use this listing instead of asking the MCP
            server again.

            - `type: "mcp_tool_listing"`

              default: mcp_tool_listing

            - `mcp_server_name: string`

            - `tools: array of BetaMCPTool`

              - `input_schema: map[unknown]`

              - `name: string`

              - `description: optional string`

        - `context_management: BetaContextManagementResponse or null`

          Context management response.

          Information about context management strategies applied during the request.

          - `applied_edits: array of BetaClearToolUses20250919EditResponse or BetaClearThinking20251015EditResponse`

            List of context management edits that were applied.

            - `BetaClearToolUses20250919EditResponse object`

              - `type: "clear_tool_uses_20250919"`

                The type of context management edit applied.

                default: clear_tool_uses_20250919

              - `cleared_input_tokens: number`

                Number of input tokens cleared by this edit.

                minimum: 0

              - `cleared_tool_uses: number`

                Number of tool uses that were cleared.

                minimum: 0

            - `BetaClearThinking20251015EditResponse object`

              - `type: "clear_thinking_20251015"`

                The type of context management edit applied.

                default: clear_thinking_20251015

              - `cleared_input_tokens: number`

                Number of input tokens cleared by this edit.

                minimum: 0

              - `cleared_thinking_turns: number`

                Number of thinking turns that were cleared.

                minimum: 0

        - `diagnostics: BetaDiagnostics or null`

          Request-level diagnostics. `null` when the request did not supply `diagnostics`, or when it did and no prompt-cache divergence was detected.

          - `cache_miss_reason: BetaCacheMissReason or null`

            Explains why the prompt cache could not fully reuse the prefix from the request identified by `diagnostics.previous_message_id`. `null` means diagnosis is still pending — the response was serialized before the background comparison completed.

            - `BetaCacheMissModelChanged object`

              A `cache_miss_reason` for a request whose `model` or `speed` differs from the previous request's.

              See the [cache diagnostics guide](https://platform.claude.com/docs/en/build-with-claude/cache-diagnostics?sdk=http#cache-miss-reason-types) to learn what to change for each reason.

              - `type: "model_changed"`

                default: model_changed

              - `cache_missed_input_tokens: number`

                Approximate number of input tokens that would have been read from cache had the prefix matched the previous request.

            - `BetaCacheMissSystemChanged object`

              A `cache_miss_reason` for a request whose `system` differs from the previous request's.

              See the [cache diagnostics guide](https://platform.claude.com/docs/en/build-with-claude/cache-diagnostics?sdk=http#cache-miss-reason-types) to learn what to change for each reason.

              - `type: "system_changed"`

                default: system_changed

              - `cache_missed_input_tokens: number`

                Approximate number of input tokens that would have been read from cache had the prefix matched the previous request.

            - `BetaCacheMissToolsChanged object`

              A `cache_miss_reason` for a request whose `tools` differ from the previous request's, for example because tools were added, removed, or reordered.

              See the [cache diagnostics guide](https://platform.claude.com/docs/en/build-with-claude/cache-diagnostics?sdk=http#cache-miss-reason-types) to learn what to change for each reason.

              - `type: "tools_changed"`

                default: tools_changed

              - `cache_missed_input_tokens: number`

                Approximate number of input tokens that would have been read from cache had the prefix matched the previous request.

            - `BetaCacheMissMessagesChanged object`

              A `cache_miss_reason` for a request whose `messages` differ from the previous request's in an earlier entry, instead of only having entries appended. The `model`, `system`, and `tools` match.

              See the [cache diagnostics guide](https://platform.claude.com/docs/en/build-with-claude/cache-diagnostics?sdk=http#cache-miss-reason-types) to learn what to change for each reason.

              - `type: "messages_changed"`

                default: messages_changed

              - `cache_missed_input_tokens: number`

                Approximate number of input tokens that would have been read from cache had the prefix matched the previous request.

            - `BetaCacheMissPreviousMessageNotFound object`

              A `cache_miss_reason` for when the API doesn't have a stored record of the request that `diagnostics.previous_message_id` references.

              This doesn't mean that this request changed.

              See the [cache diagnostics guide](https://platform.claude.com/docs/en/build-with-claude/cache-diagnostics?sdk=http#cache-miss-reason-types) to learn what to change for each reason.

              - `type: "previous_message_not_found"`

                default: previous_message_not_found

            - `BetaCacheMissUnavailable object`

              A `cache_miss_reason` for when the API can't give a diagnosis. The request itself was processed normally.

              This includes a request whose `model`, `system`, and `tools` match the previous request's but whose other prompt-affecting parameters, such as `thinking` or `tool_choice`, differ.

              See the [cache diagnostics guide](https://platform.claude.com/docs/en/build-with-claude/cache-diagnostics?sdk=http#cache-miss-reason-types) to learn what to change for each reason.

              - `type: "unavailable"`

                default: unavailable

        - `model: Model`

          The model that will complete your prompt.

          See [models](https://docs.anthropic.com/en/docs/models-overview) for additional details and options.

        - `role: "assistant"`

          Conversational role of the generated message.

          This will always be `"assistant"`.

          default: assistant

        - `stop_details: BetaStopDetails or null`

          Structured information about why model output stopped.

          This is `null` when the `stop_reason` has no additional detail to report.

          - `BetaRefusalStopDetails object`

            Structured information about a refusal.

            - `type: "refusal"`

              default: refusal

            - `category: "cyber" or "bio" or "frontier_llm" or 3 more or null`

              The policy category that triggered the refusal.

              `null` when the refusal doesn't map to a named category.

              - `"cyber"`

                The request could enable cyber harm, such as malware or exploit development. Benign cybersecurity work can also trigger this category.

              - `"bio"`

                The request could enable biological harm, such as dangerous lab methods. Beneficial life sciences work can also trigger this category.

              - `"frontier_llm"`

                The request may involve work that could speed up frontier AI development. Adjacent AI research work can also trigger this category.

              - `"reasoning_extraction"`

                The request asks the model to reproduce its internal reasoning in the response text. To get reasoning in a structured form instead, use [adaptive thinking](https://platform.claude.com/docs/en/build-with-claude/adaptive-thinking?sdk=http).

              - `"general_harms"`

                The request could be related to an area that was determined as harmful. Benign work might sometimes trigger this category.

              - `"cryptanalysis"`

                The request could help with research aimed at breaking widely used cryptography deployed in real-world systems, including legacy or deprecated schemes, or at solving the math problems that this cryptography relies on. Benign math and cybersecurity work can also trigger this category.

            - `explanation: string or null`

              Human-readable explanation of the refusal.

              This text is not guaranteed to be stable. `null` when no explanation is available for the category.

            - `fallback_credit_token: string or null`

              Opaque code that refunds the cache-miss cost when retrying this refused
              request on the fallback model. Pass it as `fallback_credit_token` on the
              retry request. Expires 5 minutes after the refusal.

              The retry is sent either with the same request body (`system`, `messages`,
              `tools`, and other render-shaping fields), or with the same body plus one
              appended `assistant` message whose content is the partial text (with any
              trailing whitespace stripped from the final text block) and paired
              server-tool blocks from this refusal — which also authorizes that
              appended turn as an assistant-prefill continuation on models that otherwise
              disallow prefill. A token minted mid-server-tool-loop whose partial content
              was continuable may only be redeemed the second way — if a same-body retry
              is rejected with a 400 saying the token must be redeemed by continuing the
              partial response, retry the second way instead. Either way: same workspace,
              same platform; a mismatch is a 400. Resending a token for an already-warm
              prefix is permitted but yields no additional credit.

              `null` when the refused model isn't eligible for a fallback credit.

            - `fallback_has_prefill_claim: boolean or null`

              Whether the accompanying `fallback_credit_token` may be redeemed with the
              appended-assistant retry form. Only set when `fallback_credit_token` is
              present.

              `true`: retry by resending the same request body plus one appended
              `assistant` message whose content is this response's `content` with any
              trailing whitespace stripped from the final text block and unpaired
              `tool_use` blocks omitted (the same appended-turn shape described on
              `fallback_credit_token`), with the token attached. `false`: retry by
              resending the original request body unchanged, with the token attached —
              the appended-assistant form is not available for this refusal (no
              continuable partial content, or the request uses `output_format` or a
              `tool_choice` that forces tool use). One exception: when the request used
              `output_format` or a forced `tool_choice` and the refusal arrived after
              server tools (including MCP connector tools) had already executed, the
              token may not be redeemable by either retry form; if the exact-body retry
              is then rejected with a 400 saying the token must be redeemed by
              continuing the partial response, discard the token and retry without it.

              Advisory: if an appended-assistant retry is rejected with a 400 despite
              `true`, fall back to resending the original request body with the token.

            - `recommended_model: string or null`

              The server's suggested retry target for this refusal. Populated when a fallback attempt could not be made (the fallback model's rate limit was exhausted, or it was overloaded); names the fallback model the caller can retry directly. Null otherwise.

            - `resumption: BetaRefusalStopDetailsResumption or null`

              Whether another model can take over the turn with a token. `null` when the request does not enable `resumption`. When it is set, `fallback_credit_token` and `fallback_has_prefill_claim` are `null`.

              - `BetaResumptionAvailableOnOtherModel object`

                This refusal has a token for another model.

                - `type: "available_on_other_model"`

                  default: available_on_other_model

                - `token: string`

                  Opaque token that lets another model take over the turn. Send the request again with `model` set to a permitted fallback target of the model that refused, without `fallbacks`, and with `resumption` set to `{"type": "enabled", "token": "..."}`, using this value as the token. To continue the turn, end `messages` in all of the complete blocks of the turn. To start again, send none of them. The token expires 5 minutes after the refusal.

              - `BetaResumptionUnavailable object`

                This stop has no token.

                - `type: "unavailable"`

                  default: unavailable

          - `BetaPauseStopDetails object`

            The server paused the turn. The caller continues it by sending the request again with the response's content at the end of `messages` in an `assistant` message. That request also sends the token, or disables `resumption`.

            - `type: "pause_turn"`

              default: pause_turn

            - `resumption: BetaStopDetailsResumption`

              Whether this stop has a token.

              - `BetaResumptionAvailable object`

                This stop has a token.

                - `type: "available"`

                  default: available

                - `token: string`

                  Opaque token that continues the turn. Send the request again with the response's content at the end of `messages` in an `assistant` message, and `resumption` set to `{"type": "enabled", "token": "..."}`, using this value as the token.

                  Store the token and send it back unchanged, within 24 hours. It can be far larger than the rest of the response, and its size and encoding can change.

              - `BetaResumptionUnavailable object`

                This stop has no token.

          - `BetaMaxTokensStopDetails object`

            The response reached `max_tokens`.

            - `type: "max_tokens"`

              default: max_tokens

            - `resumption: BetaStopDetailsResumption`

              Whether this stop has a token.

          - `BetaServerTimeoutStopDetails object`

            The response reached the server timeout.

            - `type: "server_timeout"`

              default: server_timeout

            - `resumption: BetaStopDetailsResumption`

              Whether this stop has a token.

          - `BetaEndTurnStopDetails object`

            The model reached a natural stopping point.

            - `type: "end_turn"`

              default: end_turn

          - `BetaToolUseStopDetails object`

            The model called one or more tools.

            - `type: "tool_use"`

              default: tool_use

          - `BetaStopSequenceStopDetails object`

            The model wrote a stop sequence.

            - `type: "stop_sequence"`

              default: stop_sequence

          - `BetaCompactionStopDetails object`

            The server compacted the conversation.

            - `type: "compaction"`

              default: compaction

          - `BetaModelContextWindowExceededStopDetails object`

            The turn filled the model's context window.

            - `type: "model_context_window_exceeded"`

              default: model_context_window_exceeded

          - `BetaSchemaEnforcementFailedStopDetails object`

            The model's output didn't match your schema.

            - `type: "schema_enforcement_failed"`

              default: schema_enforcement_failed

        - `stop_reason: BetaStopReason or null`

          The reason the response stopped.

          Possible values:

          * `"end_turn"`: The model reached a natural stopping point.
          * `"max_tokens"`: The response reached your `max_tokens` limit or the model's maximum.
          * `"stop_sequence"`: The model generated one of your `stop_sequences`.
          * `"tool_use"`: The model called one or more tools.
          * `"pause_turn"`: The API paused a long-running turn. To continue, send the response back as-is in another request.
          * `"refusal"`: Streaming classifiers intervened to handle a possible policy violation.
          * `"model_context_window_exceeded"`: The model reached its context window limit.
          * `"schema_enforcement_failed"`: The model's output didn't match the schema of your output format or strict tool. Discard the response, and don't run its tool calls.

          This value is null only in the `message_start` event of a streaming response.

          - `"end_turn"`

          - `"max_tokens"`

          - `"stop_sequence"`

          - `"tool_use"`

          - `"pause_turn"`

          - `"server_timeout"`

          - `"compaction"`

          - `"refusal"`

          - `"model_context_window_exceeded"`

          - `"schema_enforcement_failed"`

        - `stop_sequence: string or null`

          Which custom stop sequence was generated, if any.

          This value will be a non-null string if one of your custom stop sequences was generated.

        - `usage: BetaUsage`

          Billing and rate-limit usage.

          Anthropic's API bills and rate-limits by token counts, as tokens represent the underlying cost to our systems.

          Under the hood, the API transforms requests into a format suitable for the model. The model's output then goes through a parsing stage before becoming an API response. As a result, the token counts in `usage` will not match one-to-one with the exact visible content of an API request or response.

          For example, `output_tokens` will be non-zero, even for an empty string response from Claude.

          Total input tokens in a request is the summation of `input_tokens`, `cache_creation_input_tokens`, and `cache_read_input_tokens`.

          - `cache_creation: BetaCacheCreation or null`

            Breakdown of cached tokens by TTL

            - `ephemeral_1h_input_tokens: number`

              The number of input tokens used to create the 1 hour cache entry.

              default: 0, minimum: 0

            - `ephemeral_5m_input_tokens: number`

              The number of input tokens used to create the 5 minute cache entry.

              default: 0, minimum: 0

          - `cache_creation_input_tokens: number or null`

            The number of input tokens used to create the cache entry.

            minimum: 0

          - `cache_read_input_tokens: number or null`

            The number of input tokens read from the cache.

            minimum: 0

          - `fallback_credit: BetaFallbackCreditUsage or null`

            Outcome of the `fallback_credit_token` presented on this request.

            Present on every response to a non-batch request that carried a
            `fallback_credit_token`, in either redemption mode; absent otherwise (batch
            items accept and ignore the token and carry no outcome object).

            - `status: BetaFallbackCreditRedeemed or BetaFallbackCreditNotApplied`

              Whether the fallback-credit reprice was applied to this response's billing.

              A union discriminated on `type`. `redeemed`: the retry is billed as if
              the conversation had been on the retry model all along — including when the
              resulting shift is zero because there was nothing to move. `not_applied`:
              no reprice was applied; the arm's `reason` says why.

              - `BetaFallbackCreditRedeemed object`

                The reprice was applied: the retry is billed as if the conversation
                had been on the retry model all along.

                - `type: "redeemed"`

                  default: redeemed

              - `BetaFallbackCreditNotApplied object`

                No reprice was applied; `reason` says why.

                - `type: "not_applied"`

                  default: not_applied

                - `reason: "body_mismatch" or "continuation_excluded" or "continuation_only" or 9 more`

                  Why the reprice was not applied.

                  A closed enum; additions to the redemption-check vocabulary arrive as
                  deliberate schema updates.

                  - `"body_mismatch"`

                  - `"continuation_excluded"`

                  - `"continuation_only"`

                  - `"expired"`

                  - `"invalid_target_model"`

                  - `"not_enabled"`

                  - `"reprice_unavailable"`

                  - `"temporarily_unavailable"`

                  - `"variant_fields_present"`

                  - `"wrong_organization"`

                  - `"wrong_platform"`

                  - `"wrong_workspace"`

                - `remove_to_redeem: optional array of string or null`

                  Request fields to remove before retrying, so the retry can redeem this
                  token.

                  Present exactly when `reason` is `variant_fields_present` — never null,
                  never an empty array; absent otherwise. Fields are named only from your own request, and only after
                  the sealed variant hash matched. A served best-effort retry has already
                  been billed at normal price; nothing redeems retroactively, but a corrected
                  re-send inside the token's five-minute window can still redeem.

          - `inference_geo: string or null`

            The geographic region where inference was performed for this request.

          - `input_tokens: number`

            The number of input tokens which were used.

            minimum: 0

          - `iterations: BetaIterationsUsage or null`

            Per-iteration token usage breakdown.

            Each entry represents one sampling iteration, with its own input/output token counts and cache statistics, discriminated by `type`. For `message` entries (model sampling iterations, such as the turns of a server-side tool use loop), this allows you to:

            - Calculate the context window size from the last `message` entry
            - Understand token accumulation across server-side tool use loops

            A `compaction` entry reports the token usage of the compaction operation itself — the server-side request that summarizes the context being closed — NOT the size of the context that was compacted away, and its token counts can be much smaller than that closed context (for example, a compaction that closes a ~200k-token context can report only a few thousand tokens). Do not derive the context window size from a `compaction` entry, even when it is the last entry. A `compaction` entry's tokens are not included in the top-level `usage` fields. When an input-token trigger is in effect (the default — 150,000 tokens unless configured otherwise), each `compaction` entry closes a context that had reached at least that threshold, though the context can exceed it by the final iteration's output and tool results.

            - `BetaMessageIterationUsage object`

              Token usage for a sampling iteration.

              - `type: "message"`

                Usage for a sampling iteration

                default: message

              - `cache_creation: BetaCacheCreation or null`

                Breakdown of cached tokens by TTL

              - `cache_creation_input_tokens: number`

                The number of input tokens used to create the cache entry.

                default: 0, minimum: 0

              - `cache_read_input_tokens: number`

                The number of input tokens read from the cache.

                default: 0, minimum: 0

              - `input_tokens: number`

                The number of input tokens which were used.

                minimum: 0

              - `model: Model or null`

                The model that will complete your prompt.

                See [models](https://docs.anthropic.com/en/docs/models-overview) for additional details and options.

              - `output_tokens: number`

                The number of output tokens which were used.

                minimum: 0

            - `BetaCompactionIterationUsage object`

              Token usage for a compaction iteration.

              - `type: "compaction"`

                Usage for a compaction iteration

                default: compaction

              - `cache_creation: BetaCacheCreation or null`

                Breakdown of cached tokens by TTL

              - `cache_creation_input_tokens: number`

                The number of input tokens used to create the cache entry.

                default: 0, minimum: 0

              - `cache_read_input_tokens: number`

                The number of input tokens read from the cache.

                default: 0, minimum: 0

              - `input_tokens: number`

                The number of input tokens which were used.

                minimum: 0

              - `output_tokens: number`

                The number of output tokens which were used.

                minimum: 0

            - `BetaAdvisorMessageIterationUsage object`

              Token usage for an advisor sub-inference iteration.

              - `type: "advisor_message"`

                Usage for an advisor sub-inference iteration

                default: advisor_message

              - `cache_creation: BetaCacheCreation or null`

                Breakdown of cached tokens by TTL

              - `cache_creation_input_tokens: number`

                The number of input tokens used to create the cache entry.

                default: 0, minimum: 0

              - `cache_read_input_tokens: number`

                The number of input tokens read from the cache.

                default: 0, minimum: 0

              - `input_tokens: number`

                The number of input tokens which were used.

                minimum: 0

              - `model: Model`

                The model that will complete your prompt.

                See [models](https://docs.anthropic.com/en/docs/models-overview) for additional details and options.

              - `output_tokens: number`

                The number of output tokens which were used.

                minimum: 0

            - `BetaFallbackMessageIterationUsage object`

              Token usage for the fallback-model attempt of a server-side fallback request.

              The terminal entry of a fallback-served turn: when a fallback hop's
              output is the returned message, the entry for the iteration that
              completed it carries this type in place of `message`. A declined hop
              and the serving hop's earlier tool-loop iterations produce `message`
              entries. Whether a fallback model served the response is signalled by
              the presence of this entry in `usage.iterations`.

              - `type: "fallback_message"`

                Usage for the fallback-model attempt that served the response

                default: fallback_message

              - `cache_creation: BetaCacheCreation or null`

                Breakdown of cached tokens by TTL

              - `cache_creation_input_tokens: number`

                The number of input tokens used to create the cache entry.

                default: 0, minimum: 0

              - `cache_read_input_tokens: number`

                The number of input tokens read from the cache.

                default: 0, minimum: 0

              - `input_tokens: number`

                The number of input tokens which were used.

                minimum: 0

              - `model: Model`

                The model that will complete your prompt.

                See [models](https://docs.anthropic.com/en/docs/models-overview) for additional details and options.

              - `output_tokens: number`

                The number of output tokens which were used.

                minimum: 0

          - `output_tokens: number`

            The number of output tokens which were used.

            minimum: 0

          - `output_tokens_details: BetaOutputTokensDetails or null`

            Breakdown of output tokens by category.

            `output_tokens` remains the inclusive, authoritative total used for billing.
            This object provides a read-only decomposition for observability — for example,
            how many of the billed output tokens were spent on internal reasoning that may
            have been summarized before being returned to you.

            - `thinking_tokens: number`

              Number of output tokens the model generated as internal reasoning, including
              the thinking-block delimiter tokens.

              Reflects the raw reasoning the model produced, not the (possibly shorter)
              summarized thinking text returned in the response body. It may differ from the model's exact
              generation count by a small number of tokens. Always ≤ `output_tokens`;
              `output_tokens - thinking_tokens` approximates the non-reasoning output.

              default: 0, minimum: 0

          - `server_tool_use: BetaServerToolUsage or null`

            The number of server tool requests.

            - `web_fetch_requests: number`

              The number of web fetch tool requests.

              default: 0, minimum: 0

            - `web_search_requests: number`

              The number of web search tool requests.

              default: 0, minimum: 0

          - `service_tier: "standard" or "priority" or "batch" or null`

            If the request used the priority, standard, or batch tier.

            - `"standard"`

            - `"priority"`

            - `"batch"`

          - `speed: "standard" or "fast" or null`

            The inference speed mode used for this request.

            - `"standard"`

            - `"fast"`

        - `incomplete_content: optional array of BetaIncompleteContentBlock`

          The block that was left out of `content` because the response stopped before the block finished. `[]` when no block was left out or the block is not shown, and in `message_start`: a streaming client builds the list from the block that closes with `incomplete: true`. Do not send an item back in a request.

          - `BetaIncompleteTextBlock object`

            - `type: "incomplete_text"`

              default: incomplete_text

            - `citations: array of BetaTextCitation or null`

              - `BetaCitationCharLocation object`

              - `BetaCitationPageLocation object`

              - `BetaCitationContentBlockLocation object`

              - `BetaCitationsWebSearchResultLocation object`

              - `BetaCitationSearchResultLocation object`

            - `text: string`

          - `BetaIncompleteThinkingBlock object`

            - `type: "incomplete_thinking"`

              default: incomplete_thinking

            - `thinking: string`

          - `BetaIncompleteToolUseBlock object`

            - `type: "incomplete_tool_use"`

              default: incomplete_tool_use

            - `name: string`

            - `partial_json: string`

              The input so far. It can be empty, and it can be invalid JSON.

            - `tool_use_id: string`

            - `toolset_name: string or null`

            - `caller: optional BetaToolUseCaller`

              Which party invoked the tool call: the model directly, or a server tool on its behalf.

              - `BetaDirectCaller object`

                Tool invocation directly from the model.

              - `BetaServerToolCaller object`

                Tool invocation generated by a server-side tool.

              - `BetaServerToolCaller20260120 object`

          - `BetaIncompleteServerToolUseBlock object`

            - `type: "incomplete_server_tool_use"`

              default: incomplete_server_tool_use

            - `name: string`

            - `partial_json: string`

              The input so far. It can be empty, and it can be invalid JSON.

            - `tool_use_id: string`

            - `caller: optional BetaToolUseCaller`

              Which party invoked the tool call: the model directly, or a server tool on its behalf.

          - `BetaIncompleteMCPToolUseBlock object`

            - `type: "incomplete_mcp_tool_use"`

              default: incomplete_mcp_tool_use

            - `name: string`

            - `partial_json: string`

              The input so far. It can be empty, and it can be invalid JSON.

            - `server_name: string`

            - `tool_use_id: string`

        - `input_transformations: optional array of BetaInputTransformation or null`

          Changes the API made to the request's input before showing it to the model,
          and blocks that failed a binding check but were left unchanged: one entry per
          block, in request order. Two entry types today. `thinking_dropped` — a
          `thinking`, `redacted_thinking` or `connector_text` block from the request's
          `messages` that was removed from the prompt instead of being shown to the
          model because it failed a binding check. `thinking_mismatch_allowed` — a
          `thinking` or `redacted_thinking` block that failed the conversation check
          (the conversation before it differs from the one it was created in, or it
          carries no record of one on a model that requires it) and was shown to the
          model all the same, because that check is not enforced for this request.
          More entry types may be added over time; ignore types you do not recognize.

          Requires `anthropic-beta: thinking-binding-controls-2026-08-01`. With this
          header, models that support extended thinking always return this array, even
          if it's empty (`[]`). Without the header, the API can still remove blocks but
          won't report them. Removed blocks don't count toward `usage.input_tokens`;
          blocks left in place do. When streaming, the array arrives in `message_start`.
          If a `message_delta` event sends the array again, use the last copy. After a
          mid-stream server-side model fallback, that copy lists the entries for the
          model that served the response.

          - `BetaThinkingDroppedInputTransformation object`

            - `type: "thinking_dropped"`

              Always `thinking_dropped` for this entry type.

              default: thinking_dropped

            - `path: string`

              Where the removed block was in your request, as `messages.{i}.content.{j}`:
              `i` indexes the `messages` array you sent and `j` that message's `content`
              array — the same form error messages use.

            - `reason: "model_binding_mismatch" or "prefix_binding_mismatch" or "organization_binding_mismatch" or "end_user_binding_mismatch"`

              Which binding check removed the block: `model_binding_mismatch` — it was
              created by a model whose reasoning the requested model may not read;
              `prefix_binding_mismatch` — the conversation before it differs from the
              conversation it was created in (the rest of that turn's consecutive thinking
              blocks are removed with it, each with this reason);
              `organization_binding_mismatch` — it was created under a different
              organization (an Anthropic organization, AWS account or Google Cloud project)
              and this organization is not one of its additional organizations;
              `end_user_binding_mismatch` — it was created for a different end user, or
              was removed by the consumer-organization binding. A block that would fail
              several checks reports one reason, in this order of precedence:
              `organization_binding_mismatch`, `end_user_binding_mismatch`,
              `model_binding_mismatch`, `prefix_binding_mismatch`.

              - `"model_binding_mismatch"`

              - `"prefix_binding_mismatch"`

              - `"organization_binding_mismatch"`

              - `"end_user_binding_mismatch"`

          - `BetaThinkingMismatchAllowedInputTransformation object`

            - `type: "thinking_mismatch_allowed"`

              Always `thinking_mismatch_allowed` for this entry type.

              default: thinking_mismatch_allowed

            - `path: string`

              Where the block is in your request, as `messages.{i}.content.{j}`:
              `i` indexes the `messages` array you sent and `j` that message's `content`
              array — the same form error messages use.

            - `reason: "model_binding_mismatch" or "prefix_binding_mismatch" or "organization_binding_mismatch" or "end_user_binding_mismatch"`

              Which binding check the block failed; the block was shown to the model all
              the same. Always `prefix_binding_mismatch` today — the conversation before
              the block differs from the conversation it was created in, or the block
              carries no record of one on a model that requires it. Were the check
              enforced for this request, the block would have been removed or the request
              rejected (`thinking.block_binding.prefix_mismatch_behavior`). A removal also
              takes the rest of that turn's consecutive thinking blocks, whereas here each
              block is checked on its own, so `thinking_mismatch_allowed` entries are a
              lower bound on what enforcement would remove.

              - `"model_binding_mismatch"`

              - `"prefix_binding_mismatch"`

              - `"organization_binding_mismatch"`

              - `"end_user_binding_mismatch"`

    - `BetaMessageBatchErroredResult object`

      - `type: "errored"`

        default: errored

      - `error: BetaErrorResponse`

        - `type: "error"`

          default: error

        - `error: BetaErrorObject`

          - `BetaInvalidRequestErrorObject object`

            - `type: "invalid_request_error"`

              The broad category of the error.

              default: invalid_request_error

            - `message: string`

              A human-readable explanation of the error. Its wording can change, so don't match on it.

              default: Invalid request

          - `BetaAuthenticationErrorObject object`

            - `type: "authentication_error"`

              The broad category of the error.

              default: authentication_error

            - `message: string`

              A human-readable explanation of the error. Its wording can change, so don't match on it.

              default: Authentication error

          - `BetaBillingErrorObject object`

            - `type: "billing_error"`

              The broad category of the error.

              default: billing_error

            - `message: string`

              A human-readable explanation of the error. Its wording can change, so don't match on it.

              default: Billing error

          - `BetaPermissionErrorObject object`

            - `type: "permission_error"`

              The broad category of the error.

              default: permission_error

            - `message: string`

              A human-readable explanation of the error. Its wording can change, so don't match on it.

              default: Permission denied

          - `BetaNotFoundErrorObject object`

            - `type: "not_found_error"`

              The broad category of the error.

              default: not_found_error

            - `message: string`

              A human-readable explanation of the error. Its wording can change, so don't match on it.

              default: Not found

          - `BetaRateLimitErrorObject object`

            - `type: "rate_limit_error"`

              The broad category of the error.

              default: rate_limit_error

            - `message: string`

              A human-readable explanation of the error. Its wording can change, so don't match on it.

              default: Rate limited

          - `BetaGatewayTimeoutErrorObject object`

            - `type: "timeout_error"`

              The broad category of the error.

              default: timeout_error

            - `message: string`

              A human-readable explanation of the error. Its wording can change, so don't match on it.

              default: Request timeout

          - `BetaAPIErrorObject object`

            - `type: "api_error"`

              The broad category of the error.

              default: api_error

            - `message: string`

              A human-readable explanation of the error. Its wording can change, so don't match on it.

              default: Internal server error

          - `BetaOverloadedErrorObject object`

            - `type: "overloaded_error"`

              The broad category of the error.

              default: overloaded_error

            - `message: string`

              A human-readable explanation of the error. Its wording can change, so don't match on it.

              default: Overloaded

        - `request_id: string or null`

    - `BetaMessageBatchCanceledResult object`

      - `type: "canceled"`

        default: canceled

    - `BetaMessageBatchExpiredResult object`

      - `type: "expired"`

        default: expired

### Errors

Any method can also return the general [HTTP errors](https://platform.claude.com/docs/en/api/errors?sdk=http).

Each code below is the value of `error.details.error_code` in the response body.

- `claude_code_key_creator_not_member` (HTTP status 400)

  The API key belongs to the Claude Code workspace, and the user who created it is no longer a member of the organization or of that workspace.

- `cmek_key_disabled` (HTTP status 400)

  The workspace's customer-managed encryption key is disabled or revoked. Re-enable the key, then retry.

- `organization_on_hold` (HTTP status 400)

  Anthropic has disabled the organization for trust and safety reasons. An organization disabled for any other reason, such as billing, does not get this code. `appeal_url`, when present, is where the organization can appeal.

### Example

```bash
curl https://api.anthropic.com/v1/messages/batches/$MESSAGE_BATCH_ID/results \
    -H 'anthropic-version: 2026-10-21' \
    -H "Authorization: Bearer $ANTHROPIC_API_KEY"
```

### Example (Claude Platform on AWS)

```bash
curl https://aws-external-anthropic.$AWS_REGION.api.aws/v1/messages/batches/$MESSAGE_BATCH_ID/results \
    -H 'anthropic-version: 2026-10-21' \
    --aws-sigv4 "aws:amz:$AWS_REGION:aws-external-anthropic" \
    --user "$AWS_ACCESS_KEY_ID:$AWS_SECRET_ACCESS_KEY" \
    -H "x-amz-security-token: $AWS_SESSION_TOKEN" \
    -H "anthropic-workspace-id: $ANTHROPIC_AWS_WORKSPACE_ID"
```

### Example (Google Cloud, Anthropic managed)

```bash
curl https://claude.googleapis.com/v1/projects/$ANTHROPIC_GOOGLE_CLOUD_PROJECT/locations/global/workspaces/$ANTHROPIC_GOOGLE_CLOUD_WORKSPACE_ID/invoke/v1/messages/batches/$MESSAGE_BATCH_ID/results \
    -H 'anthropic-version: 2026-10-21' \
    -H "Authorization: Bearer $(gcloud auth application-default print-access-token)"
```

## Domain types

### Beta Deleted Message Batch

- `BetaDeletedMessageBatch object`

  - `type: "message_batch_deleted"`

    Deleted object type.

    For Message Batches, this is always `"message_batch_deleted"`.

    default: message_batch_deleted

  - `message_batch_id: string`

    ID of the Message Batch.

  - `id: string`

    **Deprecated**: Use `message_batch_id` instead; `id` always has the same value.

    ID of the Message Batch.

### Beta Message Batch

- `BetaMessageBatch object`

  - `type: "message_batch"`

    Object type.

    For Message Batches, this is always `"message_batch"`.

    default: message_batch

  - `id: string`

    Unique object identifier.

    The format and length of IDs may change over time.

  - `archived_at: string or null`

    RFC 3339 datetime string representing the time at which the Message Batch was archived and its results became unavailable.

    format: date-time

  - `cancel_initiated_at: string or null`

    RFC 3339 datetime string representing the time at which cancellation was initiated for the Message Batch. Specified only if cancellation was initiated.

    format: date-time

  - `created_at: string`

    RFC 3339 datetime string representing the time at which the Message Batch was created.

    format: date-time

  - `ended_at: string or null`

    RFC 3339 datetime string representing the time at which processing for the Message Batch ended. Specified only once processing ends.

    Processing ends when every request in a Message Batch has either succeeded, errored, canceled, or expired.

    format: date-time

  - `expires_at: string`

    RFC 3339 datetime string representing the time at which the Message Batch will expire and end processing, which is 24 hours after creation.

    format: date-time

  - `processing_status: "in_progress" or "canceling" or "ended"`

    Processing status of the Message Batch.

    - `"in_progress"`

    - `"canceling"`

    - `"ended"`

  - `request_counts: BetaMessageBatchRequestCounts`

    Tallies requests within the Message Batch, categorized by their status.

    Requests start as `processing` and move to one of the other statuses only once processing of the entire batch ends. The sum of all values always matches the total number of requests in the batch.

    - `canceled: number`

      Number of requests in the Message Batch that have been canceled.

      This is zero until processing of the entire Message Batch has ended.

      default: 0

    - `errored: number`

      Number of requests in the Message Batch that encountered an error.

      This is zero until processing of the entire Message Batch has ended.

      default: 0

    - `expired: number`

      Number of requests in the Message Batch that have expired.

      This is zero until processing of the entire Message Batch has ended.

      default: 0

    - `processing: number`

      Number of requests in the Message Batch that are processing.

      default: 0

    - `succeeded: number`

      Number of requests in the Message Batch that have completed successfully.

      This is zero until processing of the entire Message Batch has ended.

      default: 0

  - `results_url: string or null`

    URL to a `.jsonl` file containing the results of the Message Batch requests. Specified only once processing ends.

    Results in the file are not guaranteed to be in the same order as requests. Use the `custom_id` field to match results to requests.

### Beta Message Batch Canceled Result

- `BetaMessageBatchCanceledResult object`

  - `type: "canceled"`

    default: canceled

### Beta Message Batch Errored Result

- `BetaMessageBatchErroredResult object`

  - `type: "errored"`

    default: errored

  - `error: BetaErrorResponse`

    - `type: "error"`

      default: error

    - `error: BetaErrorObject`

      - `BetaInvalidRequestErrorObject object`

        - `type: "invalid_request_error"`

          The broad category of the error.

          default: invalid_request_error

        - `message: string`

          A human-readable explanation of the error. Its wording can change, so don't match on it.

          default: Invalid request

      - `BetaAuthenticationErrorObject object`

        - `type: "authentication_error"`

          The broad category of the error.

          default: authentication_error

        - `message: string`

          A human-readable explanation of the error. Its wording can change, so don't match on it.

          default: Authentication error

      - `BetaBillingErrorObject object`

        - `type: "billing_error"`

          The broad category of the error.

          default: billing_error

        - `message: string`

          A human-readable explanation of the error. Its wording can change, so don't match on it.

          default: Billing error

      - `BetaPermissionErrorObject object`

        - `type: "permission_error"`

          The broad category of the error.

          default: permission_error

        - `message: string`

          A human-readable explanation of the error. Its wording can change, so don't match on it.

          default: Permission denied

      - `BetaNotFoundErrorObject object`

        - `type: "not_found_error"`

          The broad category of the error.

          default: not_found_error

        - `message: string`

          A human-readable explanation of the error. Its wording can change, so don't match on it.

          default: Not found

      - `BetaRateLimitErrorObject object`

        - `type: "rate_limit_error"`

          The broad category of the error.

          default: rate_limit_error

        - `message: string`

          A human-readable explanation of the error. Its wording can change, so don't match on it.

          default: Rate limited

      - `BetaGatewayTimeoutErrorObject object`

        - `type: "timeout_error"`

          The broad category of the error.

          default: timeout_error

        - `message: string`

          A human-readable explanation of the error. Its wording can change, so don't match on it.

          default: Request timeout

      - `BetaAPIErrorObject object`

        - `type: "api_error"`

          The broad category of the error.

          default: api_error

        - `message: string`

          A human-readable explanation of the error. Its wording can change, so don't match on it.

          default: Internal server error

      - `BetaOverloadedErrorObject object`

        - `type: "overloaded_error"`

          The broad category of the error.

          default: overloaded_error

        - `message: string`

          A human-readable explanation of the error. Its wording can change, so don't match on it.

          default: Overloaded

    - `request_id: string or null`

### Beta Message Batch Expired Result

- `BetaMessageBatchExpiredResult object`

  - `type: "expired"`

    default: expired

### Beta Message Batch Individual Response

- `BetaMessageBatchIndividualResponse object`

  This is a single line in the response `.jsonl` file and does not represent the response as a whole.

  - `custom_id: string`

    Developer-provided ID created for each request in a Message Batch. Useful for matching results to requests, as results may be given out of request order.

    Must be unique for each request within the Message Batch.

  - `result: BetaMessageBatchResult`

    Processing result for this request.

    Contains a Message output if processing was successful, an error response if processing failed, or the reason why processing was not attempted, such as cancellation or expiration.

    - `BetaMessageBatchSucceededResult object`

      - `type: "succeeded"`

        default: succeeded

      - `message: BetaMessage`

        - `type: "message"`

          Object type.

          For Messages, this is always `"message"`.

          default: message

        - `id: string`

          Unique object identifier.

          The format and length of IDs may change over time.

        - `container: BetaContainer or null`

          Information about the container used in this request.

          This will be non-null if a container tool (e.g. code execution) was used.

          - `id: string`

            Identifier for the container used in this request

          - `expires_at: string`

            The time at which the container will expire.

            format: date-time

          - `skills: array of BetaContainerSkill or null`

            Skills loaded in the container

            - `type: "anthropic" or "custom"`

              Type of skill - either 'anthropic' (built-in) or 'custom' (user-defined)

              - `"anthropic"`

              - `"custom"`

            - `skill_id: string`

              Skill ID

              minLength: 1, maxLength: 64

            - `version: string`

              The resolved version: a skill version ID for custom skills.

              minLength: 1, maxLength: 64

        - `content: array of BetaContentBlock`

          Content generated by the model.

          This is an array of content blocks, each of which has a `type` that determines its shape.

          Example:

          ```json
          [{"type": "text", "text": "Hi, I'm Claude."}]
          ```

          If the request input `messages` ended with an `assistant` turn, then the response `content` will continue directly from that last turn. You can use this to constrain the model's output.

          For example, if the input `messages` were:

          ```json
          [
            {"role": "user", "content": "What's the Greek name for Sun? (A) Sol (B) Helios (C) Sun"},
            {"role": "assistant", "content": "The best answer is ("}
          ]
          ```

          Then the response `content` might be:

          ```json
          [{"type": "text", "text": "B)"}]
          ```

          - `BetaTextBlock object`

            - `type: "text"`

              default: text

            - `citations: array of BetaTextCitation or null`

              Citations supporting the text block.

              The type of citation returned will depend on the type of document being cited. Citing a PDF results in `page_location`, plain text results in `char_location`, and content document results in `content_block_location`.

              - `BetaCitationCharLocation object`

                - `type: "char_location"`

                  default: char_location

                - `cited_text: string`

                - `document_index: number`

                  minimum: 0

                - `document_title: string or null`

                - `end_char_index: number`

                - `file_id: string or null`

                - `start_char_index: number`

                  minimum: 0

              - `BetaCitationPageLocation object`

                - `type: "page_location"`

                  default: page_location

                - `cited_text: string`

                - `document_index: number`

                  minimum: 0

                - `document_title: string or null`

                - `end_page_number: number`

                - `file_id: string or null`

                - `start_page_number: number`

                  minimum: 1

              - `BetaCitationContentBlockLocation object`

                - `type: "content_block_location"`

                  default: content_block_location

                - `cited_text: string`

                  The full text of the cited block range, concatenated.

                  Always equals the contents of `content[start_block_index:end_block_index]` joined together. The text block is the minimal citable unit; this field is never a substring of a single block. Not counted toward output tokens, and not counted toward input tokens when sent back in subsequent turns.

                - `document_index: number`

                  minimum: 0

                - `document_title: string or null`

                - `end_block_index: number`

                  Exclusive 0-based end index of the cited block range in the source's `content` array.

                  Always greater than `start_block_index`; a single-block citation has `end_block_index = start_block_index + 1`.

                - `file_id: string or null`

                - `start_block_index: number`

                  0-based index of the first cited block in the source's `content` array.

                  minimum: 0

              - `BetaCitationsWebSearchResultLocation object`

                - `type: "web_search_result_location"`

                  default: web_search_result_location

                - `cited_text: string`

                - `encrypted_index: string`

                - `title: string or null`

                  maxLength: 512

                - `url: string`

              - `BetaCitationSearchResultLocation object`

                - `type: "search_result_location"`

                  default: search_result_location

                - `cited_text: string`

                  The full text of the cited block range, concatenated.

                  Always equals the contents of `content[start_block_index:end_block_index]` joined together. The text block is the minimal citable unit; this field is never a substring of a single block. Not counted toward output tokens, and not counted toward input tokens when sent back in subsequent turns.

                - `end_block_index: number`

                  Exclusive 0-based end index of the cited block range in the source's `content` array.

                  Always greater than `start_block_index`; a single-block citation has `end_block_index = start_block_index + 1`.

                - `search_result_index: number`

                  0-based index of the cited search result among all `search_result` content blocks in the request, in the order they appear across messages and tool results.

                  Counted separately from `document_index`; server-side web search results are not included in this count.

                  minimum: 0

                - `source: string`

                - `start_block_index: number`

                  0-based index of the first cited block in the source's `content` array.

                  minimum: 0

                - `title: string or null`

            - `text: string`

          - `BetaThinkingBlock object`

            - `type: "thinking"`

              default: thinking

            - `signature: string`

              A value used to verify that this thinking block was generated by Claude when it is passed back to the API.

              This is an opaque field and should not be interpreted or parsed. When passing thinking blocks back to the API (required when using tools with extended thinking), pass them back exactly as received, with this field intact.

              See [extended thinking](https://platform.claude.com/docs/en/build-with-claude/extended-thinking?sdk=http) for details.

            - `thinking: string`

              The text of Claude's thinking process for this block.

          - `BetaRedactedThinkingBlock object`

            - `type: "redacted_thinking"`

              default: redacted_thinking

            - `data: string`

              The contents of this redacted thinking block, returned when portions of the model's thinking were safety-redacted. This field is opaque and encrypted, with no readable content.

              Pass `redacted_thinking` blocks back to the API unchanged when continuing a multi-turn conversation.

              See [extended thinking](https://platform.claude.com/docs/en/build-with-claude/extended-thinking?sdk=http#redacted-thinking-blocks) for details.

          - `BetaToolUseBlock object`

            - `type: "tool_use"`

              default: tool_use

            - `id: string`

              pattern: ^[a-zA-Z0-9_-]+$

            - `input: map[unknown]`

            - `name: string`

              minLength: 1

            - `caller: optional BetaDirectCaller or BetaServerToolCaller or BetaServerToolCaller20260120`

              - `BetaDirectCaller object`

                Tool invocation directly from the model.

                - `type: "direct"`

              - `BetaServerToolCaller object`

                Tool invocation generated by a server-side tool.

                - `type: "code_execution_20250825"`

                - `tool_id: string`

                  pattern: ^srvtoolu_[a-zA-Z0-9_]+$

              - `BetaServerToolCaller20260120 object`

                - `type: "code_execution_20260120"`

                - `tool_id: string`

                  pattern: ^srvtoolu_[a-zA-Z0-9_]+$

            - `toolset_name: optional string or null`

              For a toolset member tool_use, the toolset family.

              minLength: 1, maxLength: 64, pattern: ^[a-zA-Z0-9_-]+$

          - `BetaServerToolUseBlock object`

            - `type: "server_tool_use"`

              default: server_tool_use

            - `id: string`

              pattern: ^srvtoolu_[a-zA-Z0-9_]+$

            - `input: map[unknown]`

            - `name: "advisor" or "web_search" or "web_fetch" or 5 more`

              - `"advisor"`

              - `"web_search"`

              - `"web_fetch"`

              - `"code_execution"`

              - `"bash_code_execution"`

              - `"text_editor_code_execution"`

              - `"tool_search_tool_regex"`

              - `"tool_search_tool_bm25"`

            - `caller: optional BetaDirectCaller or BetaServerToolCaller or BetaServerToolCaller20260120`

              - `BetaDirectCaller object`

                Tool invocation directly from the model.

              - `BetaServerToolCaller object`

                Tool invocation generated by a server-side tool.

              - `BetaServerToolCaller20260120 object`

          - `BetaWebSearchToolResultBlock object`

            - `type: "web_search_tool_result"`

              default: web_search_tool_result

            - `content: BetaWebSearchToolResultBlockContent`

              - `BetaWebSearchToolResultErrorObject object`

                - `type: "web_search_tool_result_error"`

                  default: web_search_tool_result_error

                - `error_code: BetaWebSearchToolResultErrorCode`

                  - `"invalid_tool_input"`

                  - `"unavailable"`

                  - `"max_uses_exceeded"`

                  - `"too_many_requests"`

                  - `"query_too_long"`

                  - `"request_too_large"`

              - `array of BetaWebSearchResultBlock`

                - `type: "web_search_result"`

                  default: web_search_result

                - `encrypted_content: string`

                - `page_age: string or null`

                - `title: string`

                - `url: string`

            - `tool_use_id: string`

              pattern: ^srvtoolu_[a-zA-Z0-9_]+$

            - `caller: optional BetaDirectCaller or BetaServerToolCaller or BetaServerToolCaller20260120`

              - `BetaDirectCaller object`

                Tool invocation directly from the model.

              - `BetaServerToolCaller object`

                Tool invocation generated by a server-side tool.

              - `BetaServerToolCaller20260120 object`

          - `BetaWebFetchToolResultBlock object`

            - `type: "web_fetch_tool_result"`

              default: web_fetch_tool_result

            - `content: BetaWebFetchToolResultErrorBlock or BetaWebFetchBlock`

              - `BetaWebFetchToolResultErrorBlock object`

                - `type: "web_fetch_tool_result_error"`

                  default: web_fetch_tool_result_error

                - `error_code: BetaWebFetchToolResultErrorCode`

                  - `"invalid_tool_input"`

                  - `"url_too_long"`

                  - `"url_not_allowed"`

                  - `"url_not_in_prior_context"`

                  - `"url_not_accessible"`

                  - `"unsupported_content_type"`

                  - `"too_many_requests"`

                  - `"max_uses_exceeded"`

                  - `"unavailable"`

                  - `"content_too_large"`

              - `BetaWebFetchBlock object`

                - `type: "web_fetch_result"`

                  default: web_fetch_result

                - `content: BetaDocumentBlock`

                  - `type: "document"`

                    default: document

                  - `citations: BetaCitationConfig or null`

                    Citation configuration for the document

                    - `enabled: boolean`

                      default: false

                  - `source: BetaBase64PDFSource or BetaPlainTextSource`

                    - `BetaBase64PDFSource object`

                      - `type: "base64"`

                      - `data: string`

                        format: byte

                      - `media_type: "application/pdf"`

                    - `BetaPlainTextSource object`

                      - `type: "text"`

                      - `data: string`

                      - `media_type: "text/plain"`

                  - `title: string or null`

                    The title of the document

                - `retrieved_at: string or null`

                  ISO 8601 timestamp when the content was retrieved

                - `url: string`

                  Fetched content URL

            - `tool_use_id: string`

              pattern: ^srvtoolu_[a-zA-Z0-9_]+$

            - `caller: optional BetaDirectCaller or BetaServerToolCaller or BetaServerToolCaller20260120`

              - `BetaDirectCaller object`

                Tool invocation directly from the model.

              - `BetaServerToolCaller object`

                Tool invocation generated by a server-side tool.

              - `BetaServerToolCaller20260120 object`

          - `BetaAdvisorToolResultBlock object`

            - `type: "advisor_tool_result"`

              default: advisor_tool_result

            - `content: BetaAdvisorToolResultErrorObject or BetaAdvisorResultBlock or BetaAdvisorRedactedResultBlock`

              - `BetaAdvisorToolResultErrorObject object`

                - `type: "advisor_tool_result_error"`

                  default: advisor_tool_result_error

                - `error_code: "max_uses_exceeded" or "prompt_too_long" or "too_many_requests" or 4 more`

                  - `"max_uses_exceeded"`

                  - `"prompt_too_long"`

                  - `"too_many_requests"`

                  - `"overloaded"`

                  - `"unavailable"`

                  - `"execution_time_exceeded"`

                  - `"model_not_found"`

              - `BetaAdvisorResultBlock object`

                - `type: "advisor_result"`

                  default: advisor_result

                - `stop_reason: string or null`

                  The advisor sub-inference's stop reason (same values as the top-level message `stop_reason`). `max_tokens` indicates the advisor's output was truncated at the tool's `max_tokens` value or the advisor model's policy cap.

                - `text: string`

              - `BetaAdvisorRedactedResultBlock object`

                - `type: "advisor_redacted_result"`

                  default: advisor_redacted_result

                - `encrypted_content: string`

                  Opaque blob containing the advisor's output. Round-trip verbatim; do not inspect or modify.

                - `stop_reason: string or null`

                  The advisor sub-inference's stop reason (same values as the top-level message `stop_reason`).

            - `tool_use_id: string`

              pattern: ^srvtoolu_[a-zA-Z0-9_]+$

          - `BetaCodeExecutionToolResultBlock object`

            - `type: "code_execution_tool_result"`

              default: code_execution_tool_result

            - `content: BetaCodeExecutionToolResultBlockContent`

              - `BetaCodeExecutionToolResultErrorObject object`

                - `type: "code_execution_tool_result_error"`

                  default: code_execution_tool_result_error

                - `error_code: BetaCodeExecutionToolResultErrorCode`

                  - `"invalid_tool_input"`

                  - `"unavailable"`

                  - `"too_many_requests"`

                  - `"execution_time_exceeded"`

              - `BetaCodeExecutionResultBlock object`

                - `type: "code_execution_result"`

                  default: code_execution_result

                - `content: array of BetaCodeExecutionOutputBlock`

                  - `type: "code_execution_output"`

                    default: code_execution_output

                  - `file_id: string`

                - `return_code: number`

                - `stderr: string`

                - `stdout: string`

              - `BetaEncryptedCodeExecutionResultBlock object`

                The output and exit code of Python code that Claude ran with the code execution tool, with standard output in encrypted form.

                The API returns this block in place of `code_execution_result` when the code called the web search tool.

                See the [programmatic tool calling guide](https://platform.claude.com/docs/en/agents-and-tools/tool-use/programmatic-tool-calling?sdk=http) to learn more about programmatic tool calling.

                - `type: "encrypted_code_execution_result"`

                  default: encrypted_code_execution_result

                - `content: array of BetaCodeExecutionOutputBlock`

                  - `type: "code_execution_output"`

                    default: code_execution_output

                  - `file_id: string`

                - `encrypted_stdout: string`

                - `return_code: number`

                - `stderr: string`

            - `tool_use_id: string`

              pattern: ^srvtoolu_[a-zA-Z0-9_]+$

          - `BetaBashCodeExecutionToolResultBlock object`

            - `type: "bash_code_execution_tool_result"`

              default: bash_code_execution_tool_result

            - `content: BetaBashCodeExecutionToolResultErrorObject or BetaBashCodeExecutionResultBlock`

              - `BetaBashCodeExecutionToolResultErrorObject object`

                - `type: "bash_code_execution_tool_result_error"`

                  default: bash_code_execution_tool_result_error

                - `error_code: "invalid_tool_input" or "unavailable" or "too_many_requests" or 2 more`

                  - `"invalid_tool_input"`

                  - `"unavailable"`

                  - `"too_many_requests"`

                  - `"execution_time_exceeded"`

                  - `"output_file_too_large"`

              - `BetaBashCodeExecutionResultBlock object`

                - `type: "bash_code_execution_result"`

                  default: bash_code_execution_result

                - `content: array of BetaBashCodeExecutionOutputBlock`

                  - `type: "bash_code_execution_output"`

                    default: bash_code_execution_output

                  - `file_id: string`

                - `return_code: number`

                - `stderr: string`

                - `stdout: string`

            - `tool_use_id: string`

              pattern: ^srvtoolu_[a-zA-Z0-9_]+$

          - `BetaTextEditorCodeExecutionToolResultBlock object`

            - `type: "text_editor_code_execution_tool_result"`

              default: text_editor_code_execution_tool_result

            - `content: BetaTextEditorCodeExecutionToolResultErrorObject or BetaTextEditorCodeExecutionViewResultBlock or BetaTextEditorCodeExecutionCreateResultBlock or BetaTextEditorCodeExecutionStrReplaceResultBlock`

              - `BetaTextEditorCodeExecutionToolResultErrorObject object`

                - `type: "text_editor_code_execution_tool_result_error"`

                  default: text_editor_code_execution_tool_result_error

                - `error_code: "invalid_tool_input" or "unavailable" or "too_many_requests" or 2 more`

                  - `"invalid_tool_input"`

                  - `"unavailable"`

                  - `"too_many_requests"`

                  - `"execution_time_exceeded"`

                  - `"file_not_found"`

                - `error_message: string or null`

              - `BetaTextEditorCodeExecutionViewResultBlock object`

                - `type: "text_editor_code_execution_view_result"`

                  default: text_editor_code_execution_view_result

                - `content: string`

                - `file_type: "text" or "image" or "pdf"`

                  - `"text"`

                  - `"image"`

                  - `"pdf"`

                - `num_lines: number or null`

                - `start_line: number or null`

                - `total_lines: number or null`

              - `BetaTextEditorCodeExecutionCreateResultBlock object`

                - `type: "text_editor_code_execution_create_result"`

                  default: text_editor_code_execution_create_result

                - `is_file_update: boolean`

              - `BetaTextEditorCodeExecutionStrReplaceResultBlock object`

                - `type: "text_editor_code_execution_str_replace_result"`

                  default: text_editor_code_execution_str_replace_result

                - `lines: array of string or null`

                - `new_lines: number or null`

                - `new_start: number or null`

                - `old_lines: number or null`

                - `old_start: number or null`

            - `tool_use_id: string`

              pattern: ^srvtoolu_[a-zA-Z0-9_]+$

          - `BetaToolSearchToolResultBlock object`

            - `type: "tool_search_tool_result"`

              default: tool_search_tool_result

            - `content: BetaToolSearchToolResultErrorObject or BetaToolSearchToolSearchResultBlock`

              - `BetaToolSearchToolResultErrorObject object`

                - `type: "tool_search_tool_result_error"`

                  default: tool_search_tool_result_error

                - `error_code: "invalid_tool_input" or "unavailable" or "too_many_requests" or "execution_time_exceeded"`

                  - `"invalid_tool_input"`

                  - `"unavailable"`

                  - `"too_many_requests"`

                  - `"execution_time_exceeded"`

                - `error_message: string or null`

              - `BetaToolSearchToolSearchResultBlock object`

                - `type: "tool_search_tool_search_result"`

                  default: tool_search_tool_search_result

                - `tool_references: array of BetaToolReferenceBlock`

                  - `type: "tool_reference"`

                    default: tool_reference

                  - `tool_name: string`

                    minLength: 1, maxLength: 256, pattern: ^[a-zA-Z0-9_-]{1,256}$

            - `tool_use_id: string`

              pattern: ^srvtoolu_[a-zA-Z0-9_]+$

          - `BetaMCPToolUseBlock object`

            - `type: "mcp_tool_use"`

              default: mcp_tool_use

            - `id: string`

              pattern: ^[a-zA-Z0-9_-]+$

            - `input: map[unknown]`

            - `name: string`

              The name of the MCP tool

            - `server_name: string`

              The name of the MCP server

          - `BetaMCPToolResultBlock object`

            - `type: "mcp_tool_result"`

              default: mcp_tool_result

            - `content: string or array of BetaMCPToolResultContent`

              - `string`

              - `BetaMCPToolResultBlockContent = array of BetaMCPToolResultContent`

                - `BetaTextBlock object`

                - `BetaMCPToolResultImageBlock object`

                  An image that an MCP tool returned. A `text` block takes the place of an image that is left out.

                  - `type: "image"`

                    default: image

                  - `source: BetaBase64ImageSource`

                    The image's media type and base64 data.

                    - `BetaBase64ImageSource object`

                      - `type: "base64"`

                      - `data: string`

                        format: byte

                      - `media_type: "image/jpeg" or "image/png" or "image/gif" or "image/webp"`

                        - `"image/jpeg"`

                        - `"image/png"`

                        - `"image/gif"`

                        - `"image/webp"`

            - `is_error: boolean`

              default: false

            - `tool_use_id: string`

              pattern: ^[a-zA-Z0-9_-]+$

          - `BetaContainerUploadBlock object`

            Response model for a file uploaded to the container.

            - `type: "container_upload"`

              default: container_upload

            - `file_id: string`

          - `BetaCompactionBlock object`

            A summary that stands in for the messages it summarizes.

            A block that carries a `signature` (the compact-2026-09-04 beta) never has
            null content. A block without a `signature` has null content when no
            summary was produced. A block with null content can be sent back as
            returned, and the server ignores it.

            - `type: "compaction"`

              default: compaction

            - `content: string or null`

              The summary text, or null when no summary was produced. Never null on a block that carries a `signature`.

            - `encrypted_content: string or null`

              Opaque metadata from prior compaction, to be round-tripped verbatim

            - `signature: optional string or null`

              Signature over the summary, to be sent back with the block verbatim

            - `tool_changes: optional array of BetaResponseToolAdditionBlock or BetaResponseToolRemovalBlock or null`

              Under compact-2026-09-04, the `tool_addition` and `tool_removal` blocks that take the request's `tools` to the tool set in effect when the summarized messages end. Absent, never `[]`, when those messages held no tool block or the server did not record the changes. The request's `tools` then apply after the summary, and a caller that still needs the changes sends them itself in a `role: "system"` message after the block. Send the block back unchanged. `null` and `[]` sent back mean absent.

              - `BetaResponseToolAdditionBlock object`

                An entry of a `compaction` block's `tool_changes`: a tool the
                compacted range made available, as a reference to a `tools` entry or
                MCP toolset, or as the tool definition in effect at the end of the
                range, by value. Send it back unchanged.

                - `type: "tool_addition"`

                  default: tool_addition

                - `tool: BetaResponseToolChangeToolReference or BetaResponseToolChangeMCPToolReference or BetaResponseToolChangeMCPToolsetReference or BetaToolChangeToolDefinition`

                  The tool made available: a reference to a `tools` entry or MCP toolset, or a `tool_definition` carrying the definition by value.

                  - `BetaResponseToolChangeToolReference object`

                    Reference to a single tool, by the name the model uses to call it, as
                    a `compaction` block's `tool_changes` entry reports it: a tool
                    declared in `tools` or defined by an earlier `tool_addition` block.
                    Send it back unchanged with the block.

                    - `type: "tool_reference"`

                      default: tool_reference

                    - `name: string`

                  - `BetaResponseToolChangeMCPToolReference object`

                    Reference to a single MCP tool, by its server and its name on that
                    server, as a `compaction` block's `tool_changes` entry reports it.
                    Send it back unchanged with the block.

                    - `type: "mcp_tool_reference"`

                      default: mcp_tool_reference

                    - `name: string`

                    - `server_name: string`

                  - `BetaResponseToolChangeMCPToolsetReference object`

                    Reference to every tool in the named MCP server's toolset, as a
                    `compaction` block's `tool_changes` entry reports it. Send it back
                    unchanged with the block.

                    - `type: "mcp_toolset_reference"`

                      default: mcp_toolset_reference

                    - `server_name: string`

                  - `BetaToolChangeToolDefinition object`

                    A tool defined by value, as a `compaction` block's `tool_changes` entry
                    reports it: `definition` is the tool's definition as it was sent, in the
                    form of a `tools` entry, without `cache_control`. Send it back unchanged
                    with the block.

                    - `type: "tool_definition"`

                      default: tool_definition

                    - `definition: BetaResponseToolUnion`

                      - `BetaResponseTool object`

                        A custom tool definition, as sent.

                        - `type: optional "custom" or null`

                        - `input_schema: BetaResponseToolInputSchema`

                          [JSON schema](https://json-schema.org/draft/2020-12) for this tool's input.

                          This defines the shape of the `input` that your tool accepts and that the model will produce.

                          - `type: "object"`

                          - `properties: optional map[unknown] or null`

                          - `required: optional array of string or null`

                        - `name: string`

                          Name of the tool.

                          This is how the tool will be called by the model and in `tool_use` blocks.

                          minLength: 1, maxLength: 128, pattern: ^[a-zA-Z0-9_-]{1,128}$

                        - `allowed_callers: optional array of "direct" or "code_execution_20250825" or "code_execution_20260120" or "code_execution_20260521"`

                          - `"direct"`

                          - `"code_execution_20250825"`

                          - `"code_execution_20260120"`

                          - `"code_execution_20260521"`

                        - `defer_loading: optional boolean`

                          If true, tool will not be included in initial system prompt. Only loaded when returned via tool_reference from tool search.

                        - `description: optional string`

                          Description of what this tool does.

                          Tool descriptions should be as detailed as possible. The more information that the model has about what the tool is and how to use it, the better it will perform. You can use natural language descriptions to reinforce important aspects of the tool input JSON schema.

                        - `eager_input_streaming: optional boolean or null`

                          Enable eager input streaming for this tool. When true, tool input parameters will be streamed incrementally as they are generated, and types will be inferred on-the-fly rather than buffering the full JSON output. When false, streaming is disabled for this tool even if the fine-grained-tool-streaming beta is active. When null (default), uses the default behavior based on beta headers.

                        - `input_examples: optional array of map[unknown]`

                        - `strict: optional boolean`

                          When true, guarantees schema validation on tool names and inputs

                      - `BetaToolBash20241022 object`

                        - `type: "bash_20241022"`

                        - `name: "bash"`

                          Name of the tool.

                          This is how the tool will be called by the model and in `tool_use` blocks.

                        - `allowed_callers: optional array of "direct" or "code_execution_20250825" or "code_execution_20260120" or "code_execution_20260521"`

                          - `"direct"`

                          - `"code_execution_20250825"`

                          - `"code_execution_20260120"`

                          - `"code_execution_20260521"`

                        - `cache_control: optional BetaCacheControlEphemeral or null`

                          Create a cache control breakpoint at this content block.

                          - `type: "ephemeral"`

                          - `ttl: optional "5m" or "1h"`

                            The time-to-live for the cache control breakpoint.

                            This may be one the following values:

                            - `5m`: 5 minutes
                            - `1h`: 1 hour

                            Defaults to `5m`. See [prompt caching pricing](https://platform.claude.com/docs/en/build-with-claude/prompt-caching?sdk=http) for details.

                            - `"5m"`

                            - `"1h"`

                        - `defer_loading: optional boolean`

                          If true, tool will not be included in initial system prompt. Only loaded when returned via tool_reference from tool search.

                        - `input_examples: optional array of map[unknown]`

                        - `strict: optional boolean`

                          When true, guarantees schema validation on tool names and inputs

                      - `BetaToolBash20250124 object`

                        - `type: "bash_20250124"`

                        - `name: "bash"`

                          Name of the tool.

                          This is how the tool will be called by the model and in `tool_use` blocks.

                        - `allowed_callers: optional array of "direct" or "code_execution_20250825" or "code_execution_20260120" or "code_execution_20260521"`

                          - `"direct"`

                          - `"code_execution_20250825"`

                          - `"code_execution_20260120"`

                          - `"code_execution_20260521"`

                        - `cache_control: optional BetaCacheControlEphemeral or null`

                          Create a cache control breakpoint at this content block.

                        - `defer_loading: optional boolean`

                          If true, tool will not be included in initial system prompt. Only loaded when returned via tool_reference from tool search.

                        - `input_examples: optional array of map[unknown]`

                        - `strict: optional boolean`

                          When true, guarantees schema validation on tool names and inputs

                      - `BetaCodeExecutionTool20250522 object`

                        - `type: "code_execution_20250522"`

                        - `name: "code_execution"`

                          Name of the tool.

                          This is how the tool will be called by the model and in `tool_use` blocks.

                        - `allowed_callers: optional array of "direct" or "code_execution_20250825" or "code_execution_20260120" or "code_execution_20260521"`

                          - `"direct"`

                          - `"code_execution_20250825"`

                          - `"code_execution_20260120"`

                          - `"code_execution_20260521"`

                        - `cache_control: optional BetaCacheControlEphemeral or null`

                          Create a cache control breakpoint at this content block.

                        - `defer_loading: optional boolean`

                          If true, tool will not be included in initial system prompt. Only loaded when returned via tool_reference from tool search.

                        - `strict: optional boolean`

                          When true, guarantees schema validation on tool names and inputs

                      - `BetaCodeExecutionTool20250825 object`

                        - `type: "code_execution_20250825"`

                        - `name: "code_execution"`

                          Name of the tool.

                          This is how the tool will be called by the model and in `tool_use` blocks.

                        - `allowed_callers: optional array of "direct" or "code_execution_20250825" or "code_execution_20260120" or "code_execution_20260521"`

                          - `"direct"`

                          - `"code_execution_20250825"`

                          - `"code_execution_20260120"`

                          - `"code_execution_20260521"`

                        - `cache_control: optional BetaCacheControlEphemeral or null`

                          Create a cache control breakpoint at this content block.

                        - `defer_loading: optional boolean`

                          If true, tool will not be included in initial system prompt. Only loaded when returned via tool_reference from tool search.

                        - `strict: optional boolean`

                          When true, guarantees schema validation on tool names and inputs

                      - `BetaCodeExecutionTool20260120 object`

                        A `tools` entry for the code execution tool, version `code_execution_20260120`. It adds REPL state persistence to version `code_execution_20250825`.

                        REPL state persistence applies with programmatic tool calling. With it, the Python interpreter state, such as variable bindings, persists across requests that reuse the container.

                        See the [code execution tool guide](https://platform.claude.com/docs/en/agents-and-tools/tool-use/code-execution-tool?sdk=http#tool-versions) to learn what each tool version adds.

                        - `type: "code_execution_20260120"`

                        - `name: "code_execution"`

                          Name of the tool.

                          This is how the tool will be called by the model and in `tool_use` blocks.

                        - `allowed_callers: optional array of "direct" or "code_execution_20250825" or "code_execution_20260120" or "code_execution_20260521"`

                          - `"direct"`

                          - `"code_execution_20250825"`

                          - `"code_execution_20260120"`

                          - `"code_execution_20260521"`

                        - `cache_control: optional BetaCacheControlEphemeral or null`

                          Create a cache control breakpoint at this content block.

                        - `defer_loading: optional boolean`

                          If true, tool will not be included in initial system prompt. Only loaded when returned via tool_reference from tool search.

                        - `strict: optional boolean`

                          When true, guarantees schema validation on tool names and inputs

                      - `BetaCodeExecutionTool20260521 object`

                        Code execution tool with REPL state persistence.

                        - `type: "code_execution_20260521"`

                        - `name: "code_execution"`

                          Name of the tool.

                          This is how the tool will be called by the model and in `tool_use` blocks.

                        - `allowed_callers: optional array of "direct" or "code_execution_20250825" or "code_execution_20260120" or "code_execution_20260521"`

                          - `"direct"`

                          - `"code_execution_20250825"`

                          - `"code_execution_20260120"`

                          - `"code_execution_20260521"`

                        - `cache_control: optional BetaCacheControlEphemeral or null`

                          Create a cache control breakpoint at this content block.

                        - `defer_loading: optional boolean`

                          If true, tool will not be included in initial system prompt. Only loaded when returned via tool_reference from tool search.

                        - `strict: optional boolean`

                          When true, guarantees schema validation on tool names and inputs

                      - `BetaBrowserToolset20260801 object`

                        The browser toolset: a single `tools[]` entry (carrying no
                        `name`) that declares the browser tool family. The model is served
                        the family's tool with any members disabled via `configs` removed
                        from its schema.

                        - `type: "browser_toolset_20260801"`

                        - `cache_control: optional BetaCacheControlEphemeral or null`

                          Create a cache control breakpoint at this content block.

                        - `configs: optional BetaBrowserToolsetConfigs or null`

                          Sparse per-member overrides, keyed by member name. Absent, null, and {} are equivalent; a member's defaults apply wherever its key is absent.

                          - `type: optional BetaBrowserTypeConfig or null`

                            `type`'s config overrides.

                            - `defer_loading: optional boolean or null`

                              Defer loading for this member. Must resolve to the same value on every enabled member of the toolset.

                            - `enabled: optional boolean or null`

                              Whether this member is offered to the model. Default is per member, per the toolset's documentation. A member whose enabled resolves false is withheld from the served schema.

                          - `close_tab: optional BetaBrowserCloseTabConfig or null`

                            `close_tab`'s config overrides.

                            - `defer_loading: optional boolean or null`

                              Defer loading for this member. Must resolve to the same value on every enabled member of the toolset.

                            - `enabled: optional boolean or null`

                              Whether this member is offered to the model. Default is per member, per the toolset's documentation. A member whose enabled resolves false is withheld from the served schema.

                          - `double_click: optional BetaBrowserDoubleClickConfig or null`

                            `double_click`'s config overrides.

                            - `defer_loading: optional boolean or null`

                              Defer loading for this member. Must resolve to the same value on every enabled member of the toolset.

                            - `enabled: optional boolean or null`

                              Whether this member is offered to the model. Default is per member, per the toolset's documentation. A member whose enabled resolves false is withheld from the served schema.

                          - `file_upload: optional BetaBrowserFileUploadConfig or null`

                            `file_upload`'s config overrides.

                            - `defer_loading: optional boolean or null`

                              Defer loading for this member. Must resolve to the same value on every enabled member of the toolset.

                            - `enabled: optional boolean or null`

                              Whether this member is offered to the model. Default is per member, per the toolset's documentation. A member whose enabled resolves false is withheld from the served schema.

                          - `find: optional BetaBrowserFindConfig or null`

                            `find`'s config overrides.

                            - `defer_loading: optional boolean or null`

                              Defer loading for this member. Must resolve to the same value on every enabled member of the toolset.

                            - `enabled: optional boolean or null`

                              Whether this member is offered to the model. Default is per member, per the toolset's documentation. A member whose enabled resolves false is withheld from the served schema.

                          - `form_input: optional BetaBrowserFormInputConfig or null`

                            `form_input`'s config overrides.

                            - `defer_loading: optional boolean or null`

                              Defer loading for this member. Must resolve to the same value on every enabled member of the toolset.

                            - `enabled: optional boolean or null`

                              Whether this member is offered to the model. Default is per member, per the toolset's documentation. A member whose enabled resolves false is withheld from the served schema.

                          - `get_page_text: optional BetaBrowserGetPageTextConfig or null`

                            `get_page_text`'s config overrides.

                            - `defer_loading: optional boolean or null`

                              Defer loading for this member. Must resolve to the same value on every enabled member of the toolset.

                            - `enabled: optional boolean or null`

                              Whether this member is offered to the model. Default is per member, per the toolset's documentation. A member whose enabled resolves false is withheld from the served schema.

                          - `hold_key: optional BetaBrowserHoldKeyConfig or null`

                            `hold_key`'s config overrides.

                            - `defer_loading: optional boolean or null`

                              Defer loading for this member. Must resolve to the same value on every enabled member of the toolset.

                            - `enabled: optional boolean or null`

                              Whether this member is offered to the model. Default is per member, per the toolset's documentation. A member whose enabled resolves false is withheld from the served schema.

                          - `hover: optional BetaBrowserHoverConfig or null`

                            `hover`'s config overrides.

                            - `defer_loading: optional boolean or null`

                              Defer loading for this member. Must resolve to the same value on every enabled member of the toolset.

                            - `enabled: optional boolean or null`

                              Whether this member is offered to the model. Default is per member, per the toolset's documentation. A member whose enabled resolves false is withheld from the served schema.

                          - `javascript_exec: optional BetaBrowserJavaScriptExecConfig or null`

                            `javascript_exec`'s config overrides.

                            - `defer_loading: optional boolean or null`

                              Defer loading for this member. Must resolve to the same value on every enabled member of the toolset.

                            - `enabled: optional boolean or null`

                              Whether this member is offered to the model. Default is per member, per the toolset's documentation. A member whose enabled resolves false is withheld from the served schema.

                          - `key: optional BetaBrowserKeyConfig or null`

                            `key`'s config overrides.

                            - `defer_loading: optional boolean or null`

                              Defer loading for this member. Must resolve to the same value on every enabled member of the toolset.

                            - `enabled: optional boolean or null`

                              Whether this member is offered to the model. Default is per member, per the toolset's documentation. A member whose enabled resolves false is withheld from the served schema.

                          - `left_click: optional BetaBrowserLeftClickConfig or null`

                            `left_click`'s config overrides.

                            - `defer_loading: optional boolean or null`

                              Defer loading for this member. Must resolve to the same value on every enabled member of the toolset.

                            - `enabled: optional boolean or null`

                              Whether this member is offered to the model. Default is per member, per the toolset's documentation. A member whose enabled resolves false is withheld from the served schema.

                          - `left_click_drag: optional BetaBrowserLeftClickDragConfig or null`

                            `left_click_drag`'s config overrides.

                            - `defer_loading: optional boolean or null`

                              Defer loading for this member. Must resolve to the same value on every enabled member of the toolset.

                            - `enabled: optional boolean or null`

                              Whether this member is offered to the model. Default is per member, per the toolset's documentation. A member whose enabled resolves false is withheld from the served schema.

                          - `left_mouse_down: optional BetaBrowserLeftMouseDownConfig or null`

                            `left_mouse_down`'s config overrides.

                            - `defer_loading: optional boolean or null`

                              Defer loading for this member. Must resolve to the same value on every enabled member of the toolset.

                            - `enabled: optional boolean or null`

                              Whether this member is offered to the model. Default is per member, per the toolset's documentation. A member whose enabled resolves false is withheld from the served schema.

                          - `left_mouse_up: optional BetaBrowserLeftMouseUpConfig or null`

                            `left_mouse_up`'s config overrides.

                            - `defer_loading: optional boolean or null`

                              Defer loading for this member. Must resolve to the same value on every enabled member of the toolset.

                            - `enabled: optional boolean or null`

                              Whether this member is offered to the model. Default is per member, per the toolset's documentation. A member whose enabled resolves false is withheld from the served schema.

                          - `list_tabs: optional BetaBrowserListTabsConfig or null`

                            `list_tabs`'s config overrides.

                            - `defer_loading: optional boolean or null`

                              Defer loading for this member. Must resolve to the same value on every enabled member of the toolset.

                            - `enabled: optional boolean or null`

                              Whether this member is offered to the model. Default is per member, per the toolset's documentation. A member whose enabled resolves false is withheld from the served schema.

                          - `middle_click: optional BetaBrowserMiddleClickConfig or null`

                            `middle_click`'s config overrides.

                            - `defer_loading: optional boolean or null`

                              Defer loading for this member. Must resolve to the same value on every enabled member of the toolset.

                            - `enabled: optional boolean or null`

                              Whether this member is offered to the model. Default is per member, per the toolset's documentation. A member whose enabled resolves false is withheld from the served schema.

                          - `mouse_move: optional BetaBrowserMouseMoveConfig or null`

                            `mouse_move`'s config overrides.

                            - `defer_loading: optional boolean or null`

                              Defer loading for this member. Must resolve to the same value on every enabled member of the toolset.

                            - `enabled: optional boolean or null`

                              Whether this member is offered to the model. Default is per member, per the toolset's documentation. A member whose enabled resolves false is withheld from the served schema.

                          - `navigate: optional BetaBrowserNavigateConfig or null`

                            `navigate`'s config overrides.

                            - `defer_loading: optional boolean or null`

                              Defer loading for this member. Must resolve to the same value on every enabled member of the toolset.

                            - `enabled: optional boolean or null`

                              Whether this member is offered to the model. Default is per member, per the toolset's documentation. A member whose enabled resolves false is withheld from the served schema.

                          - `new_tab: optional BetaBrowserNewTabConfig or null`

                            `new_tab`'s config overrides.

                            - `defer_loading: optional boolean or null`

                              Defer loading for this member. Must resolve to the same value on every enabled member of the toolset.

                            - `enabled: optional boolean or null`

                              Whether this member is offered to the model. Default is per member, per the toolset's documentation. A member whose enabled resolves false is withheld from the served schema.

                          - `read_console: optional BetaBrowserReadConsoleConfig or null`

                            `read_console`'s config overrides.

                            - `defer_loading: optional boolean or null`

                              Defer loading for this member. Must resolve to the same value on every enabled member of the toolset.

                            - `enabled: optional boolean or null`

                              Whether this member is offered to the model. Default is per member, per the toolset's documentation. A member whose enabled resolves false is withheld from the served schema.

                          - `read_network: optional BetaBrowserReadNetworkConfig or null`

                            `read_network`'s config overrides.

                            - `defer_loading: optional boolean or null`

                              Defer loading for this member. Must resolve to the same value on every enabled member of the toolset.

                            - `enabled: optional boolean or null`

                              Whether this member is offered to the model. Default is per member, per the toolset's documentation. A member whose enabled resolves false is withheld from the served schema.

                          - `read_page: optional BetaBrowserReadPageConfig or null`

                            `read_page`'s config overrides.

                            - `defer_loading: optional boolean or null`

                              Defer loading for this member. Must resolve to the same value on every enabled member of the toolset.

                            - `enabled: optional boolean or null`

                              Whether this member is offered to the model. Default is per member, per the toolset's documentation. A member whose enabled resolves false is withheld from the served schema.

                          - `right_click: optional BetaBrowserRightClickConfig or null`

                            `right_click`'s config overrides.

                            - `defer_loading: optional boolean or null`

                              Defer loading for this member. Must resolve to the same value on every enabled member of the toolset.

                            - `enabled: optional boolean or null`

                              Whether this member is offered to the model. Default is per member, per the toolset's documentation. A member whose enabled resolves false is withheld from the served schema.

                          - `screenshot: optional BetaBrowserScreenshotConfig or null`

                            `screenshot`'s config overrides.

                            - `defer_loading: optional boolean or null`

                              Defer loading for this member. Must resolve to the same value on every enabled member of the toolset.

                            - `enabled: optional boolean or null`

                              Whether this member is offered to the model. Default is per member, per the toolset's documentation. A member whose enabled resolves false is withheld from the served schema.

                          - `scroll: optional BetaBrowserScrollConfig or null`

                            `scroll`'s config overrides.

                            - `defer_loading: optional boolean or null`

                              Defer loading for this member. Must resolve to the same value on every enabled member of the toolset.

                            - `enabled: optional boolean or null`

                              Whether this member is offered to the model. Default is per member, per the toolset's documentation. A member whose enabled resolves false is withheld from the served schema.

                          - `scroll_to: optional BetaBrowserScrollToConfig or null`

                            `scroll_to`'s config overrides.

                            - `defer_loading: optional boolean or null`

                              Defer loading for this member. Must resolve to the same value on every enabled member of the toolset.

                            - `enabled: optional boolean or null`

                              Whether this member is offered to the model. Default is per member, per the toolset's documentation. A member whose enabled resolves false is withheld from the served schema.

                          - `switch_tab: optional BetaBrowserSwitchTabConfig or null`

                            `switch_tab`'s config overrides.

                            - `defer_loading: optional boolean or null`

                              Defer loading for this member. Must resolve to the same value on every enabled member of the toolset.

                            - `enabled: optional boolean or null`

                              Whether this member is offered to the model. Default is per member, per the toolset's documentation. A member whose enabled resolves false is withheld from the served schema.

                          - `triple_click: optional BetaBrowserTripleClickConfig or null`

                            `triple_click`'s config overrides.

                            - `defer_loading: optional boolean or null`

                              Defer loading for this member. Must resolve to the same value on every enabled member of the toolset.

                            - `enabled: optional boolean or null`

                              Whether this member is offered to the model. Default is per member, per the toolset's documentation. A member whose enabled resolves false is withheld from the served schema.

                          - `wait: optional BetaBrowserWaitConfig or null`

                            `wait`'s config overrides.

                            - `defer_loading: optional boolean or null`

                              Defer loading for this member. Must resolve to the same value on every enabled member of the toolset.

                            - `enabled: optional boolean or null`

                              Whether this member is offered to the model. Default is per member, per the toolset's documentation. A member whose enabled resolves false is withheld from the served schema.

                          - `zoom: optional BetaBrowserZoomConfig or null`

                            `zoom`'s config overrides.

                            - `defer_loading: optional boolean or null`

                              Defer loading for this member. Must resolve to the same value on every enabled member of the toolset.

                            - `enabled: optional boolean or null`

                              Whether this member is offered to the model. Default is per member, per the toolset's documentation. A member whose enabled resolves false is withheld from the served schema.

                      - `BetaToolComputerUse20241022 object`

                        - `type: "computer_20241022"`

                        - `display_height_px: number`

                          The height of the display in pixels.

                          minimum: 1

                        - `display_width_px: number`

                          The width of the display in pixels.

                          minimum: 1

                        - `name: "computer"`

                          Name of the tool.

                          This is how the tool will be called by the model and in `tool_use` blocks.

                        - `allowed_callers: optional array of "direct" or "code_execution_20250825" or "code_execution_20260120" or "code_execution_20260521"`

                          - `"direct"`

                          - `"code_execution_20250825"`

                          - `"code_execution_20260120"`

                          - `"code_execution_20260521"`

                        - `cache_control: optional BetaCacheControlEphemeral or null`

                          Create a cache control breakpoint at this content block.

                        - `defer_loading: optional boolean`

                          If true, tool will not be included in initial system prompt. Only loaded when returned via tool_reference from tool search.

                        - `display_number: optional number or null`

                          The X11 display number (e.g. 0, 1) for the display.

                          minimum: 0

                        - `input_examples: optional array of map[unknown]`

                        - `strict: optional boolean`

                          When true, guarantees schema validation on tool names and inputs

                      - `BetaMemoryTool20250818 object`

                        - `type: "memory_20250818"`

                        - `name: "memory"`

                          Name of the tool.

                          This is how the tool will be called by the model and in `tool_use` blocks.

                        - `allowed_callers: optional array of "direct" or "code_execution_20250825" or "code_execution_20260120" or "code_execution_20260521"`

                          - `"direct"`

                          - `"code_execution_20250825"`

                          - `"code_execution_20260120"`

                          - `"code_execution_20260521"`

                        - `cache_control: optional BetaCacheControlEphemeral or null`

                          Create a cache control breakpoint at this content block.

                        - `defer_loading: optional boolean`

                          If true, tool will not be included in initial system prompt. Only loaded when returned via tool_reference from tool search.

                        - `input_examples: optional array of map[unknown]`

                        - `strict: optional boolean`

                          When true, guarantees schema validation on tool names and inputs

                      - `BetaToolComputerUse20250124 object`

                        - `type: "computer_20250124"`

                        - `display_height_px: number`

                          The height of the display in pixels.

                          minimum: 1

                        - `display_width_px: number`

                          The width of the display in pixels.

                          minimum: 1

                        - `name: "computer"`

                          Name of the tool.

                          This is how the tool will be called by the model and in `tool_use` blocks.

                        - `allowed_callers: optional array of "direct" or "code_execution_20250825" or "code_execution_20260120" or "code_execution_20260521"`

                          - `"direct"`

                          - `"code_execution_20250825"`

                          - `"code_execution_20260120"`

                          - `"code_execution_20260521"`

                        - `cache_control: optional BetaCacheControlEphemeral or null`

                          Create a cache control breakpoint at this content block.

                        - `defer_loading: optional boolean`

                          If true, tool will not be included in initial system prompt. Only loaded when returned via tool_reference from tool search.

                        - `display_number: optional number or null`

                          The X11 display number (e.g. 0, 1) for the display.

                          minimum: 0

                        - `input_examples: optional array of map[unknown]`

                        - `strict: optional boolean`

                          When true, guarantees schema validation on tool names and inputs

                      - `BetaToolTextEditor20241022 object`

                        - `type: "text_editor_20241022"`

                        - `name: "str_replace_editor"`

                          Name of the tool.

                          This is how the tool will be called by the model and in `tool_use` blocks.

                        - `allowed_callers: optional array of "direct" or "code_execution_20250825" or "code_execution_20260120" or "code_execution_20260521"`

                          - `"direct"`

                          - `"code_execution_20250825"`

                          - `"code_execution_20260120"`

                          - `"code_execution_20260521"`

                        - `cache_control: optional BetaCacheControlEphemeral or null`

                          Create a cache control breakpoint at this content block.

                        - `defer_loading: optional boolean`

                          If true, tool will not be included in initial system prompt. Only loaded when returned via tool_reference from tool search.

                        - `input_examples: optional array of map[unknown]`

                        - `strict: optional boolean`

                          When true, guarantees schema validation on tool names and inputs

                      - `BetaToolComputerUse20251124 object`

                        - `type: "computer_20251124"`

                        - `display_height_px: number`

                          The height of the display in pixels.

                          minimum: 1

                        - `display_width_px: number`

                          The width of the display in pixels.

                          minimum: 1

                        - `name: "computer"`

                          Name of the tool.

                          This is how the tool will be called by the model and in `tool_use` blocks.

                        - `allowed_callers: optional array of "direct" or "code_execution_20250825" or "code_execution_20260120" or "code_execution_20260521"`

                          - `"direct"`

                          - `"code_execution_20250825"`

                          - `"code_execution_20260120"`

                          - `"code_execution_20260521"`

                        - `cache_control: optional BetaCacheControlEphemeral or null`

                          Create a cache control breakpoint at this content block.

                        - `defer_loading: optional boolean`

                          If true, tool will not be included in initial system prompt. Only loaded when returned via tool_reference from tool search.

                        - `display_number: optional number or null`

                          The X11 display number (e.g. 0, 1) for the display.

                          minimum: 0

                        - `enable_zoom: optional boolean`

                          Whether to enable an action to take a zoomed-in screenshot of the screen.

                        - `input_examples: optional array of map[unknown]`

                        - `strict: optional boolean`

                          When true, guarantees schema validation on tool names and inputs

                      - `BetaComputerToolset20260801 object`

                        The computer toolset: a single `tools[]` entry (carrying no
                        `name`) that declares the computer tool family. The model is
                        served the family's tool with any members disabled via `configs`
                        removed from its schema. Every member is enabled by default, zoom
                        included. The single-tool options `display_number` and
                        `enable_zoom` are not fields of a toolset entry — it carries only
                        `type`, `configs`, and `cache_control`; zoom is controlled
                        via `configs.zoom.enabled`.

                        - `type: "computer_toolset_20260801"`

                        - `cache_control: optional BetaCacheControlEphemeral or null`

                          Create a cache control breakpoint at this content block.

                        - `configs: optional BetaComputerToolsetConfigs or null`

                          Sparse per-member overrides, keyed by member name. Absent, null, and {} are equivalent; a member's defaults apply wherever its key is absent.

                          - `type: optional BetaComputerTypeConfig or null`

                            `type`'s config overrides.

                            - `defer_loading: optional boolean or null`

                              Defer loading for this member. Must resolve to the same value on every enabled member of the toolset.

                            - `enabled: optional boolean or null`

                              Whether this member is offered to the model. Default is per member, per the toolset's documentation. A member whose enabled resolves false is withheld from the served schema.

                          - `cursor_position: optional BetaComputerCursorPositionConfig or null`

                            `cursor_position`'s config overrides.

                            - `defer_loading: optional boolean or null`

                              Defer loading for this member. Must resolve to the same value on every enabled member of the toolset.

                            - `enabled: optional boolean or null`

                              Whether this member is offered to the model. Default is per member, per the toolset's documentation. A member whose enabled resolves false is withheld from the served schema.

                          - `double_click: optional BetaComputerDoubleClickConfig or null`

                            `double_click`'s config overrides.

                            - `defer_loading: optional boolean or null`

                              Defer loading for this member. Must resolve to the same value on every enabled member of the toolset.

                            - `enabled: optional boolean or null`

                              Whether this member is offered to the model. Default is per member, per the toolset's documentation. A member whose enabled resolves false is withheld from the served schema.

                          - `hold_key: optional BetaComputerHoldKeyConfig or null`

                            `hold_key`'s config overrides.

                            - `defer_loading: optional boolean or null`

                              Defer loading for this member. Must resolve to the same value on every enabled member of the toolset.

                            - `enabled: optional boolean or null`

                              Whether this member is offered to the model. Default is per member, per the toolset's documentation. A member whose enabled resolves false is withheld from the served schema.

                          - `key: optional BetaComputerKeyConfig or null`

                            `key`'s config overrides.

                            - `defer_loading: optional boolean or null`

                              Defer loading for this member. Must resolve to the same value on every enabled member of the toolset.

                            - `enabled: optional boolean or null`

                              Whether this member is offered to the model. Default is per member, per the toolset's documentation. A member whose enabled resolves false is withheld from the served schema.

                          - `left_click: optional BetaComputerLeftClickConfig or null`

                            `left_click`'s config overrides.

                            - `defer_loading: optional boolean or null`

                              Defer loading for this member. Must resolve to the same value on every enabled member of the toolset.

                            - `enabled: optional boolean or null`

                              Whether this member is offered to the model. Default is per member, per the toolset's documentation. A member whose enabled resolves false is withheld from the served schema.

                          - `left_click_drag: optional BetaComputerLeftClickDragConfig or null`

                            `left_click_drag`'s config overrides.

                            - `defer_loading: optional boolean or null`

                              Defer loading for this member. Must resolve to the same value on every enabled member of the toolset.

                            - `enabled: optional boolean or null`

                              Whether this member is offered to the model. Default is per member, per the toolset's documentation. A member whose enabled resolves false is withheld from the served schema.

                          - `left_mouse_down: optional BetaComputerLeftMouseDownConfig or null`

                            `left_mouse_down`'s config overrides.

                            - `defer_loading: optional boolean or null`

                              Defer loading for this member. Must resolve to the same value on every enabled member of the toolset.

                            - `enabled: optional boolean or null`

                              Whether this member is offered to the model. Default is per member, per the toolset's documentation. A member whose enabled resolves false is withheld from the served schema.

                          - `left_mouse_up: optional BetaComputerLeftMouseUpConfig or null`

                            `left_mouse_up`'s config overrides.

                            - `defer_loading: optional boolean or null`

                              Defer loading for this member. Must resolve to the same value on every enabled member of the toolset.

                            - `enabled: optional boolean or null`

                              Whether this member is offered to the model. Default is per member, per the toolset's documentation. A member whose enabled resolves false is withheld from the served schema.

                          - `middle_click: optional BetaComputerMiddleClickConfig or null`

                            `middle_click`'s config overrides.

                            - `defer_loading: optional boolean or null`

                              Defer loading for this member. Must resolve to the same value on every enabled member of the toolset.

                            - `enabled: optional boolean or null`

                              Whether this member is offered to the model. Default is per member, per the toolset's documentation. A member whose enabled resolves false is withheld from the served schema.

                          - `mouse_move: optional BetaComputerMouseMoveConfig or null`

                            `mouse_move`'s config overrides.

                            - `defer_loading: optional boolean or null`

                              Defer loading for this member. Must resolve to the same value on every enabled member of the toolset.

                            - `enabled: optional boolean or null`

                              Whether this member is offered to the model. Default is per member, per the toolset's documentation. A member whose enabled resolves false is withheld from the served schema.

                          - `right_click: optional BetaComputerRightClickConfig or null`

                            `right_click`'s config overrides.

                            - `defer_loading: optional boolean or null`

                              Defer loading for this member. Must resolve to the same value on every enabled member of the toolset.

                            - `enabled: optional boolean or null`

                              Whether this member is offered to the model. Default is per member, per the toolset's documentation. A member whose enabled resolves false is withheld from the served schema.

                          - `screenshot: optional BetaComputerScreenshotConfig or null`

                            `screenshot`'s config overrides.

                            - `defer_loading: optional boolean or null`

                              Defer loading for this member. Must resolve to the same value on every enabled member of the toolset.

                            - `enabled: optional boolean or null`

                              Whether this member is offered to the model. Default is per member, per the toolset's documentation. A member whose enabled resolves false is withheld from the served schema.

                          - `scroll: optional BetaComputerScrollConfig or null`

                            `scroll`'s config overrides.

                            - `defer_loading: optional boolean or null`

                              Defer loading for this member. Must resolve to the same value on every enabled member of the toolset.

                            - `enabled: optional boolean or null`

                              Whether this member is offered to the model. Default is per member, per the toolset's documentation. A member whose enabled resolves false is withheld from the served schema.

                          - `triple_click: optional BetaComputerTripleClickConfig or null`

                            `triple_click`'s config overrides.

                            - `defer_loading: optional boolean or null`

                              Defer loading for this member. Must resolve to the same value on every enabled member of the toolset.

                            - `enabled: optional boolean or null`

                              Whether this member is offered to the model. Default is per member, per the toolset's documentation. A member whose enabled resolves false is withheld from the served schema.

                          - `wait: optional BetaComputerWaitConfig or null`

                            `wait`'s config overrides.

                            - `defer_loading: optional boolean or null`

                              Defer loading for this member. Must resolve to the same value on every enabled member of the toolset.

                            - `enabled: optional boolean or null`

                              Whether this member is offered to the model. Default is per member, per the toolset's documentation. A member whose enabled resolves false is withheld from the served schema.

                          - `zoom: optional BetaComputerZoomConfig or null`

                            `zoom`'s config overrides.

                            - `defer_loading: optional boolean or null`

                              Defer loading for this member. Must resolve to the same value on every enabled member of the toolset.

                            - `enabled: optional boolean or null`

                              Whether this member is offered to the model. Default is per member, per the toolset's documentation. A member whose enabled resolves false is withheld from the served schema.

                      - `BetaToolTextEditor20250124 object`

                        - `type: "text_editor_20250124"`

                        - `name: "str_replace_editor"`

                          Name of the tool.

                          This is how the tool will be called by the model and in `tool_use` blocks.

                        - `allowed_callers: optional array of "direct" or "code_execution_20250825" or "code_execution_20260120" or "code_execution_20260521"`

                          - `"direct"`

                          - `"code_execution_20250825"`

                          - `"code_execution_20260120"`

                          - `"code_execution_20260521"`

                        - `cache_control: optional BetaCacheControlEphemeral or null`

                          Create a cache control breakpoint at this content block.

                        - `defer_loading: optional boolean`

                          If true, tool will not be included in initial system prompt. Only loaded when returned via tool_reference from tool search.

                        - `input_examples: optional array of map[unknown]`

                        - `strict: optional boolean`

                          When true, guarantees schema validation on tool names and inputs

                      - `BetaToolTextEditor20250429 object`

                        - `type: "text_editor_20250429"`

                        - `name: "str_replace_based_edit_tool"`

                          Name of the tool.

                          This is how the tool will be called by the model and in `tool_use` blocks.

                        - `allowed_callers: optional array of "direct" or "code_execution_20250825" or "code_execution_20260120" or "code_execution_20260521"`

                          - `"direct"`

                          - `"code_execution_20250825"`

                          - `"code_execution_20260120"`

                          - `"code_execution_20260521"`

                        - `cache_control: optional BetaCacheControlEphemeral or null`

                          Create a cache control breakpoint at this content block.

                        - `defer_loading: optional boolean`

                          If true, tool will not be included in initial system prompt. Only loaded when returned via tool_reference from tool search.

                        - `input_examples: optional array of map[unknown]`

                        - `strict: optional boolean`

                          When true, guarantees schema validation on tool names and inputs

                      - `BetaToolTextEditor20250728 object`

                        - `type: "text_editor_20250728"`

                        - `name: "str_replace_based_edit_tool"`

                          Name of the tool.

                          This is how the tool will be called by the model and in `tool_use` blocks.

                        - `allowed_callers: optional array of "direct" or "code_execution_20250825" or "code_execution_20260120" or "code_execution_20260521"`

                          - `"direct"`

                          - `"code_execution_20250825"`

                          - `"code_execution_20260120"`

                          - `"code_execution_20260521"`

                        - `cache_control: optional BetaCacheControlEphemeral or null`

                          Create a cache control breakpoint at this content block.

                        - `defer_loading: optional boolean`

                          If true, tool will not be included in initial system prompt. Only loaded when returned via tool_reference from tool search.

                        - `input_examples: optional array of map[unknown]`

                        - `max_characters: optional number or null`

                          Maximum number of characters to display when viewing a file. If not specified, defaults to displaying the full file.

                          minimum: 1

                        - `strict: optional boolean`

                          When true, guarantees schema validation on tool names and inputs

                      - `BetaWebSearchTool20250305 object`

                        - `type: "web_search_20250305"`

                        - `name: "web_search"`

                          Name of the tool.

                          This is how the tool will be called by the model and in `tool_use` blocks.

                        - `allowed_callers: optional array of "direct" or "code_execution_20250825" or "code_execution_20260120" or "code_execution_20260521"`

                          - `"direct"`

                          - `"code_execution_20250825"`

                          - `"code_execution_20260120"`

                          - `"code_execution_20260521"`

                        - `allowed_domains: optional array of string or null`

                          If provided, only these domains will be included in results. Cannot be used alongside `blocked_domains`.

                        - `blocked_domains: optional array of string or null`

                          If provided, these domains will never appear in results. Cannot be used alongside `allowed_domains`.

                        - `cache_control: optional BetaCacheControlEphemeral or null`

                          Create a cache control breakpoint at this content block.

                        - `defer_loading: optional boolean`

                          If true, tool will not be included in initial system prompt. Only loaded when returned via tool_reference from tool search.

                        - `max_uses: optional number or null`

                          Maximum number of times the tool can be used in the API request.

                          minimum: 1

                        - `strict: optional boolean`

                          When true, guarantees schema validation on tool names and inputs

                        - `user_location: optional BetaUserLocation or null`

                          Parameters for the user's location. Used to provide more relevant search results.

                          - `type: "approximate"`

                          - `city: optional string or null`

                            The city of the user.

                            minLength: 1, maxLength: 255

                          - `country: optional string or null`

                            The two letter [ISO country code](https://en.wikipedia.org/wiki/ISO_3166-1_alpha-2) of the user.

                            minLength: 2, maxLength: 2

                          - `region: optional string or null`

                            The region of the user.

                            minLength: 1, maxLength: 255

                          - `timezone: optional string or null`

                            The [IANA timezone](https://nodatime.org/TimeZones) of the user.

                            minLength: 1, maxLength: 255

                      - `BetaWebFetchTool20250910 object`

                        - `type: "web_fetch_20250910"`

                        - `name: "web_fetch"`

                          Name of the tool.

                          This is how the tool will be called by the model and in `tool_use` blocks.

                        - `allowed_callers: optional array of "direct" or "code_execution_20250825" or "code_execution_20260120" or "code_execution_20260521"`

                          - `"direct"`

                          - `"code_execution_20250825"`

                          - `"code_execution_20260120"`

                          - `"code_execution_20260521"`

                        - `allowed_domains: optional array of string or null`

                          List of domains to allow fetching from

                        - `blocked_domains: optional array of string or null`

                          List of domains to block fetching from

                        - `cache_control: optional BetaCacheControlEphemeral or null`

                          Create a cache control breakpoint at this content block.

                        - `citations: optional BetaCitationsConfigParam or null`

                          Citations configuration for fetched documents. Citations are disabled by default.

                          - `enabled: optional boolean`

                        - `defer_loading: optional boolean`

                          If true, tool will not be included in initial system prompt. Only loaded when returned via tool_reference from tool search.

                        - `max_content_tokens: optional number or null`

                          Maximum number of tokens used by including web page text content in the context. The limit is approximate and does not apply to binary content such as PDFs.

                          minimum: 1

                        - `max_uses: optional number or null`

                          Maximum number of times the tool can be used in the API request.

                          minimum: 1

                        - `strict: optional boolean`

                          When true, guarantees schema validation on tool names and inputs

                        - `url_sources: optional BetaWebFetchURLSources or null`

                          Which sources contribute to the set of URLs the tool may fetch. Omitted means every source.

                          - `client_tool_results: optional BetaWebFetchURLSourceAll or BetaWebFetchURLSourceNone or BetaWebFetchURLSourceOnly or BetaWebFetchURLSourceExcept`

                            Which client tools' results contribute fetchable URLs: "all", "none", or an only or except list of client tool names from tools[].

                            - `BetaWebFetchURLSourceAll object`

                              The `url_sources` variant under which a source contributes in
                              full: every result of the tool filter's source, or all user input.

                              - `type: "all"`

                            - `BetaWebFetchURLSourceNone object`

                              The `url_sources` variant under which a source contributes nothing:
                              no result of the tool filter's source, or no user input.

                              - `type: "none"`

                            - `BetaWebFetchURLSourceOnly object`

                              The tool filter variant under which only the named tools' results
                              contribute.

                              - `type: "only"`

                              - `tools: array of BetaWebFetchURLSourceToolReference`

                                - `type: "tool_reference"`

                                - `name: string`

                            - `BetaWebFetchURLSourceExcept object`

                              The tool filter variant under which every result but the named
                              tools' contributes.

                              - `type: "except"`

                              - `tools: array of BetaWebFetchURLSourceToolReference`

                                - `type: "tool_reference"`

                                - `name: string`

                          - `server_tool_results: optional BetaWebFetchURLSourceAll or BetaWebFetchURLSourceNone or BetaWebFetchURLSourceOnly or BetaWebFetchURLSourceExcept`

                            Which server tools' results contribute fetchable URLs: "all", "none", or an only or except list of server tool names from tools[]; only web_search and web_fetch results ever contribute.

                            - `BetaWebFetchURLSourceAll object`

                              The `url_sources` variant under which a source contributes in
                              full: every result of the tool filter's source, or all user input.

                            - `BetaWebFetchURLSourceNone object`

                              The `url_sources` variant under which a source contributes nothing:
                              no result of the tool filter's source, or no user input.

                            - `BetaWebFetchURLSourceOnly object`

                              The tool filter variant under which only the named tools' results
                              contribute.

                            - `BetaWebFetchURLSourceExcept object`

                              The tool filter variant under which every result but the named
                              tools' contributes.

                          - `user_input: optional BetaWebFetchURLSourceAll or BetaWebFetchURLSourceNone`

                            Whether URLs in user messages are fetchable: "all" or "none".

                            - `BetaWebFetchURLSourceAll object`

                              The `url_sources` variant under which a source contributes in
                              full: every result of the tool filter's source, or all user input.

                            - `BetaWebFetchURLSourceNone object`

                              The `url_sources` variant under which a source contributes nothing:
                              no result of the tool filter's source, or no user input.

                      - `BetaWebSearchTool20260209 object`

                        - `type: "web_search_20260209"`

                        - `name: "web_search"`

                          Name of the tool.

                          This is how the tool will be called by the model and in `tool_use` blocks.

                        - `allowed_callers: optional array of "direct" or "code_execution_20250825" or "code_execution_20260120" or "code_execution_20260521"`

                          - `"direct"`

                          - `"code_execution_20250825"`

                          - `"code_execution_20260120"`

                          - `"code_execution_20260521"`

                        - `allowed_domains: optional array of string or null`

                          If provided, only these domains will be included in results. Cannot be used alongside `blocked_domains`.

                        - `blocked_domains: optional array of string or null`

                          If provided, these domains will never appear in results. Cannot be used alongside `allowed_domains`.

                        - `cache_control: optional BetaCacheControlEphemeral or null`

                          Create a cache control breakpoint at this content block.

                        - `defer_loading: optional boolean`

                          If true, tool will not be included in initial system prompt. Only loaded when returned via tool_reference from tool search.

                        - `max_uses: optional number or null`

                          Maximum number of times the tool can be used in the API request.

                          minimum: 1

                        - `strict: optional boolean`

                          When true, guarantees schema validation on tool names and inputs

                        - `user_location: optional BetaUserLocation or null`

                          Parameters for the user's location. Used to provide more relevant search results.

                      - `BetaWebFetchTool20260209 object`

                        - `type: "web_fetch_20260209"`

                        - `name: "web_fetch"`

                          Name of the tool.

                          This is how the tool will be called by the model and in `tool_use` blocks.

                        - `allowed_callers: optional array of "direct" or "code_execution_20250825" or "code_execution_20260120" or "code_execution_20260521"`

                          - `"direct"`

                          - `"code_execution_20250825"`

                          - `"code_execution_20260120"`

                          - `"code_execution_20260521"`

                        - `allowed_domains: optional array of string or null`

                          List of domains to allow fetching from

                        - `blocked_domains: optional array of string or null`

                          List of domains to block fetching from

                        - `cache_control: optional BetaCacheControlEphemeral or null`

                          Create a cache control breakpoint at this content block.

                        - `citations: optional BetaCitationsConfigParam or null`

                          Citations configuration for fetched documents. Citations are disabled by default.

                        - `defer_loading: optional boolean`

                          If true, tool will not be included in initial system prompt. Only loaded when returned via tool_reference from tool search.

                        - `max_content_tokens: optional number or null`

                          Maximum number of tokens used by including web page text content in the context. The limit is approximate and does not apply to binary content such as PDFs.

                          minimum: 1

                        - `max_uses: optional number or null`

                          Maximum number of times the tool can be used in the API request.

                          minimum: 1

                        - `strict: optional boolean`

                          When true, guarantees schema validation on tool names and inputs

                        - `url_sources: optional BetaWebFetchURLSources or null`

                          Which sources contribute to the set of URLs the tool may fetch. Omitted means every source.

                      - `BetaWebFetchTool20260309 object`

                        Web fetch tool with use_cache parameter for bypassing cached content.

                        - `type: "web_fetch_20260309"`

                        - `name: "web_fetch"`

                          Name of the tool.

                          This is how the tool will be called by the model and in `tool_use` blocks.

                        - `allowed_callers: optional array of "direct" or "code_execution_20250825" or "code_execution_20260120" or "code_execution_20260521"`

                          - `"direct"`

                          - `"code_execution_20250825"`

                          - `"code_execution_20260120"`

                          - `"code_execution_20260521"`

                        - `allowed_domains: optional array of string or null`

                          List of domains to allow fetching from

                        - `blocked_domains: optional array of string or null`

                          List of domains to block fetching from

                        - `cache_control: optional BetaCacheControlEphemeral or null`

                          Create a cache control breakpoint at this content block.

                        - `citations: optional BetaCitationsConfigParam or null`

                          Citations configuration for fetched documents. Citations are disabled by default.

                        - `defer_loading: optional boolean`

                          If true, tool will not be included in initial system prompt. Only loaded when returned via tool_reference from tool search.

                        - `max_content_tokens: optional number or null`

                          Maximum number of tokens used by including web page text content in the context. The limit is approximate and does not apply to binary content such as PDFs.

                          minimum: 1

                        - `max_uses: optional number or null`

                          Maximum number of times the tool can be used in the API request.

                          minimum: 1

                        - `strict: optional boolean`

                          When true, guarantees schema validation on tool names and inputs

                        - `url_sources: optional BetaWebFetchURLSources or null`

                          Which sources contribute to the set of URLs the tool may fetch. Omitted means every source.

                        - `use_cache: optional boolean`

                          Whether to use cached content. Set to false to bypass the cache and fetch fresh content. Only set to false when the user explicitly requests fresh content or when fetching rapidly-changing sources.

                      - `BetaWebSearchTool20260318 object`

                        - `type: "web_search_20260318"`

                        - `name: "web_search"`

                          Name of the tool.

                          This is how the tool will be called by the model and in `tool_use` blocks.

                        - `allowed_callers: optional array of "direct" or "code_execution_20250825" or "code_execution_20260120" or "code_execution_20260521"`

                          - `"direct"`

                          - `"code_execution_20250825"`

                          - `"code_execution_20260120"`

                          - `"code_execution_20260521"`

                        - `allowed_domains: optional array of string or null`

                          If provided, only these domains will be included in results. Cannot be used alongside `blocked_domains`.

                        - `blocked_domains: optional array of string or null`

                          If provided, these domains will never appear in results. Cannot be used alongside `allowed_domains`.

                        - `cache_control: optional BetaCacheControlEphemeral or null`

                          Create a cache control breakpoint at this content block.

                        - `defer_loading: optional boolean`

                          If true, tool will not be included in initial system prompt. Only loaded when returned via tool_reference from tool search.

                        - `max_uses: optional number or null`

                          Maximum number of times the tool can be used in the API request.

                          minimum: 1

                        - `response_inclusion: optional "full" or "excluded"`

                          How this tool's result blocks appear in the API response when the result was consumed by a completed code_execution call in the same turn. 'full' returns the complete content (default). 'excluded' drops the nested server_tool_use and result block pair entirely. Results from direct calls, or from code_execution calls that paused before completing, are always returned in full so they can be sent back on the next turn.

                          - `"full"`

                          - `"excluded"`

                        - `strict: optional boolean`

                          When true, guarantees schema validation on tool names and inputs

                        - `user_location: optional BetaUserLocation or null`

                          Parameters for the user's location. Used to provide more relevant search results.

                      - `BetaWebFetchTool20260318 object`

                        - `type: "web_fetch_20260318"`

                        - `name: "web_fetch"`

                          Name of the tool.

                          This is how the tool will be called by the model and in `tool_use` blocks.

                        - `allowed_callers: optional array of "direct" or "code_execution_20250825" or "code_execution_20260120" or "code_execution_20260521"`

                          - `"direct"`

                          - `"code_execution_20250825"`

                          - `"code_execution_20260120"`

                          - `"code_execution_20260521"`

                        - `allowed_domains: optional array of string or null`

                          List of domains to allow fetching from

                        - `blocked_domains: optional array of string or null`

                          List of domains to block fetching from

                        - `cache_control: optional BetaCacheControlEphemeral or null`

                          Create a cache control breakpoint at this content block.

                        - `citations: optional BetaCitationsConfigParam or null`

                          Citations configuration for fetched documents. Citations are disabled by default.

                        - `defer_loading: optional boolean`

                          If true, tool will not be included in initial system prompt. Only loaded when returned via tool_reference from tool search.

                        - `max_content_tokens: optional number or null`

                          Maximum number of tokens used by including web page text content in the context. The limit is approximate and does not apply to binary content such as PDFs.

                          minimum: 1

                        - `max_uses: optional number or null`

                          Maximum number of times the tool can be used in the API request.

                          minimum: 1

                        - `response_inclusion: optional "full" or "excluded"`

                          How this tool's result blocks appear in the API response when the result was consumed by a completed code_execution call in the same turn. 'full' returns the complete content (default). 'excluded' drops the nested server_tool_use and result block pair entirely. Results from direct calls, or from code_execution calls that paused before completing, are always returned in full so they can be sent back on the next turn.

                          - `"full"`

                          - `"excluded"`

                        - `strict: optional boolean`

                          When true, guarantees schema validation on tool names and inputs

                        - `url_sources: optional BetaWebFetchURLSources or null`

                          Which sources contribute to the set of URLs the tool may fetch. Omitted means every source.

                        - `use_cache: optional boolean`

                          Whether to use cached content. Set to false to bypass the cache and fetch fresh content. Only set to false when the user explicitly requests fresh content or when fetching rapidly-changing sources.

                      - `BetaAdvisorTool20260301 object`

                        - `type: "advisor_20260301"`

                        - `model: Model`

                          The model that will complete your prompt.

                          See [models](https://docs.anthropic.com/en/docs/models-overview) for additional details and options.

                          - `"claude-opus-5-6"`

                            Powerful intelligence for coding, knowledge work, and long-running agents

                          - `"claude-sonnet-5-6"`

                            Efficient model for coding and agents

                          - `"claude-fable-5-2"`

                            Built for the most ambitious work in coding, enterprise workflows, and the sciences

                          - `"claude-mythos-5-2"`

                            Built for the most demanding cybersecurity and life sciences research, available through verification programs

                          - `"claude-haiku-5-5"`

                            Fastest model for high-volume, real-time tasks

                          - `"claude-sonnet-5-5"`

                            Efficient model for coding and agents

                          - `"claude-fable-5-1"`

                            Frontier intelligence for ambitious tasks across coding, scientific discovery, and enterprise workflows

                          - `"claude-opus-5-5"`

                            Powerful intelligence for coding, knowledge work, and long-running agents

                          - `"claude-mythos-5-1"`

                            Our most capable model for cybersecurity and biology research, available through trusted access programs

                          - `"claude-sonnet-5"`

                            Efficient model for coding and agents

                          - `"claude-fable-5"`

                            Next generation of intelligence for the hardest knowledge work and coding problems

                          - `"claude-mythos-5"`

                            Most capable model for cybersecurity and biology research

                          - `"claude-opus-5"`

                            Powerful intelligence for long-running agents and coding

                          - `"claude-opus-4-8"`

                            Powerful intelligence for long-running agents and coding

                          - `"claude-opus-4-7"`

                            Powerful intelligence for long-running agents and coding

                          - `"claude-opus-4-6"`

                            Powerful intelligence for long-running agents and coding

                          - `"claude-sonnet-4-6"`

                            Best combination of speed and intelligence

                          - `"claude-haiku-4-5"`

                          - `"claude-haiku-4-5-20251001"`

                          - `"claude-opus-4-5"`

                            **Deprecated**: Will reach end-of-life on January 22, 2027. Please migrate to claude-opus-5-5. Visit https://docs.anthropic.com/en/docs/resources/model-deprecations for more information.

                            Powerful intelligence for long-running agents and coding

                          - `"claude-opus-4-5-20251101"`

                            **Deprecated**: Will reach end-of-life on January 22, 2027. Please migrate to claude-opus-5-5. Visit https://docs.anthropic.com/en/docs/resources/model-deprecations for more information.

                            Powerful intelligence for long-running agents and coding

                          - `string`

                        - `name: "advisor"`

                          Name of the tool.

                          This is how the tool will be called by the model and in `tool_use` blocks.

                        - `allowed_callers: optional array of "direct" or "code_execution_20250825" or "code_execution_20260120" or "code_execution_20260521"`

                          - `"direct"`

                          - `"code_execution_20250825"`

                          - `"code_execution_20260120"`

                          - `"code_execution_20260521"`

                        - `cache_control: optional BetaCacheControlEphemeral or null`

                          Create a cache control breakpoint at this content block.

                        - `caching: optional BetaCacheControlEphemeral or null`

                          Caching for the advisor's own prompt. When set, each advisor call writes a cache entry at the given TTL so subsequent calls in the same conversation read the stable prefix. When omitted, the advisor prompt is not cached.

                        - `defer_loading: optional boolean`

                          If true, tool will not be included in initial system prompt. Only loaded when returned via tool_reference from tool search.

                        - `max_tokens: optional number or null`

                          Bounds the advisor's total output (thinking + text) per call. When the advisor hits this cap, the returned advisor_result or advisor_redacted_result block carries stop_reason='max_tokens', and a truncation note is appended to the advice text the worker model sees (inside the encrypted blob in redacted mode). When set, the API also passes the advisor its remaining-token budget, so the advisor shapes its output toward the cap. When omitted, the advisor model's default output cap applies and the API doesn't pass a budget.

                          minimum: 1024

                        - `max_uses: optional number or null`

                          Maximum number of times the tool can be used in the API request.

                          minimum: 1

                        - `strict: optional boolean`

                          When true, guarantees schema validation on tool names and inputs

                      - `BetaToolSearchToolBM25_20251119 object`

                        - `type: "tool_search_tool_bm25_20251119" or "tool_search_tool_bm25"`

                          - `"tool_search_tool_bm25_20251119"`

                          - `"tool_search_tool_bm25"`

                        - `name: "tool_search_tool_bm25"`

                          Name of the tool.

                          This is how the tool will be called by the model and in `tool_use` blocks.

                        - `allowed_callers: optional array of "direct" or "code_execution_20250825" or "code_execution_20260120" or "code_execution_20260521"`

                          - `"direct"`

                          - `"code_execution_20250825"`

                          - `"code_execution_20260120"`

                          - `"code_execution_20260521"`

                        - `cache_control: optional BetaCacheControlEphemeral or null`

                          Create a cache control breakpoint at this content block.

                        - `defer_loading: optional boolean`

                          If true, tool will not be included in initial system prompt. Only loaded when returned via tool_reference from tool search.

                        - `strict: optional boolean`

                          When true, guarantees schema validation on tool names and inputs

                      - `BetaToolSearchToolRegex20251119 object`

                        - `type: "tool_search_tool_regex_20251119" or "tool_search_tool_regex"`

                          - `"tool_search_tool_regex_20251119"`

                          - `"tool_search_tool_regex"`

                        - `name: "tool_search_tool_regex"`

                          Name of the tool.

                          This is how the tool will be called by the model and in `tool_use` blocks.

                        - `allowed_callers: optional array of "direct" or "code_execution_20250825" or "code_execution_20260120" or "code_execution_20260521"`

                          - `"direct"`

                          - `"code_execution_20250825"`

                          - `"code_execution_20260120"`

                          - `"code_execution_20260521"`

                        - `cache_control: optional BetaCacheControlEphemeral or null`

                          Create a cache control breakpoint at this content block.

                        - `defer_loading: optional boolean`

                          If true, tool will not be included in initial system prompt. Only loaded when returned via tool_reference from tool search.

                        - `strict: optional boolean`

                          When true, guarantees schema validation on tool names and inputs

                      - `BetaMCPToolset object`

                        Configuration for a group of tools from an MCP server.

                        Allows configuring enabled status and defer_loading for all tools
                        from an MCP server, with optional per-tool overrides.

                        - `type: "mcp_toolset"`

                        - `mcp_server_name: string`

                          Name of the MCP server to configure tools for

                          minLength: 1, maxLength: 255

                        - `cache_control: optional BetaCacheControlEphemeral or null`

                          Create a cache control breakpoint at this content block.

                        - `configs: optional map[BetaMCPToolConfig] or null`

                          Configuration overrides for specific tools, keyed by tool name

                          - `defer_loading: optional boolean`

                          - `enabled: optional boolean`

                        - `default_config: optional BetaMCPToolDefaultConfig`

                          Default configuration applied to all tools from this server

                          - `defer_loading: optional boolean`

                          - `enabled: optional boolean`

                        - `tools: optional array of BetaMCPToolParam or null`

                          The server's tool listing, pinned: when present, the server is not asked for its tools before sampling and exactly these entries, with `default_config` and `configs` applied, are the toolset's tools. Copy it from the `mcp_tool_listing` block of an earlier response.

                          - `input_schema: map[unknown]`

                            The tool's input schema as the MCP server lists it, verbatim.

                          - `name: string`

                            The tool's name as the MCP server lists it (not prefixed with the server name).

                            minLength: 1

                          - `description: optional string or null`

                            The tool's description as the MCP server lists it.

                      - `BetaWaitTool20261101 object`

                        The tool that the model calls when it has nothing to do until a running
                        tool call has a result.

                        Declare it from the first request of a conversation, so that `tools` does not
                        change midway. A request must declare it once `messages` holds a `tool_result`
                        whose `status` is `running`, or a later result for the same call.

                        The API does not wait. After a `wait` call, send your next request when a
                        result is ready, or when any `timeout_seconds` in the `wait` call's input or
                        your `max_wait_seconds` has passed. In that request, answer the `wait` call
                        with a `tool_result` of its own, and send each ready result as a `tool_result`
                        with the `tool_use_id` of the call that it belongs to.

                        - `type: "wait_20261101"`

                        - `name: "wait"`

                          Name of the tool.

                          This is how the tool will be called by the model and in `tool_use` blocks.

                        - `cache_control: optional BetaCacheControlEphemeral or null`

                          Create a cache control breakpoint at this content block.

                        - `max_wait_seconds: optional number`

                          The longest that one wait may last, in seconds. The model is told this limit. The API does not enforce it, so your code must end the wait.

                          minimum: 1, maximum: 86400

              - `BetaResponseToolRemovalBlock object`

                An entry of a `compaction` block's `tool_changes`: a tool of the
                request's `tools` (or an MCP tool or toolset) that the compacted range
                withdrew. Send it back unchanged.

                - `type: "tool_removal"`

                  default: tool_removal

                - `tool: BetaResponseToolChangeToolReference or BetaResponseToolChangeMCPToolReference or BetaResponseToolChangeMCPToolsetReference`

                  A reference to the withdrawn `tools` entry, MCP tool or MCP toolset.

                  - `BetaResponseToolChangeToolReference object`

                    Reference to a single tool, by the name the model uses to call it, as
                    a `compaction` block's `tool_changes` entry reports it: a tool
                    declared in `tools` or defined by an earlier `tool_addition` block.
                    Send it back unchanged with the block.

                  - `BetaResponseToolChangeMCPToolReference object`

                    Reference to a single MCP tool, by its server and its name on that
                    server, as a `compaction` block's `tool_changes` entry reports it.
                    Send it back unchanged with the block.

                  - `BetaResponseToolChangeMCPToolsetReference object`

                    Reference to every tool in the named MCP server's toolset, as a
                    `compaction` block's `tool_changes` entry reports it. Send it back
                    unchanged with the block.

          - `BetaFallbackBlock object`

            Marks the point in `content` where one model's output gives way to the next.

            One block appears per hop where a preceding model actually ran this turn and
            declined. A turn where no preceding model ran and declined has no such
            boundary and carries no block — the signal for whether a fallback model
            served the response is the presence of a `fallback_message` entry in
            `usage.iterations`, not this block.

            The block is treated like a server-tool content block for streaming: it
            arrives via the standard `content_block_start` / `content_block_stop`
            pair and carries no deltas.

            - `type: "fallback"`

              default: fallback

            - `from: BetaFallbackInfo`

              The model whose output ends at this point — the model that declined at this hop. When the declining hop is the requested model, its `model` echoes the top-level `model` string the caller sent (alias or canonical); when the declining hop is a fallback model, its `model` is that model's canonical id.

              - `model: Model`

                The model that will complete your prompt.

                See [models](https://docs.anthropic.com/en/docs/models-overview) for additional details and options.

            - `to: BetaFallbackInfo`

              The fallback model producing the content that follows this block. Its `model` is always the canonical id.

            - `trigger: BetaFallbackRefusalTrigger`

              What caused the `from` model to hand over at this hop.

              - `type: "refusal"`

                default: refusal

              - `category: "cyber" or "bio" or "frontier_llm" or 3 more or null`

                The policy category that triggered the `from` model's refusal at this hop. `null` when the refusal doesn't map to a named category. Same vocabulary as `stop_details.category`.

                - `"cyber"`

                  The request could enable cyber harm, such as malware or exploit development. Benign cybersecurity work can also trigger this category.

                - `"bio"`

                  The request could enable biological harm, such as dangerous lab methods. Beneficial life sciences work can also trigger this category.

                - `"frontier_llm"`

                  The request may involve work that could speed up frontier AI development. Adjacent AI research work can also trigger this category.

                - `"reasoning_extraction"`

                  The request asks the model to reproduce its internal reasoning in the response text. To get reasoning in a structured form instead, use [adaptive thinking](https://platform.claude.com/docs/en/build-with-claude/adaptive-thinking?sdk=http).

                - `"general_harms"`

                  The request could be related to an area that was determined as harmful. Benign work might sometimes trigger this category.

                - `"cryptanalysis"`

                  The request could help with research aimed at breaking widely used cryptography deployed in real-world systems, including legacy or deprecated schemes, or at solving the math problems that this cryptography relies on. Benign math and cybersecurity work can also trigger this category.

          - `BetaMCPToolListingBlock object`

            The tool listing the server fetched from an MCP server while producing
            this response. Send the assistant message back unchanged, this block
            included, so later requests use this listing instead of asking the MCP
            server again.

            - `type: "mcp_tool_listing"`

              default: mcp_tool_listing

            - `mcp_server_name: string`

            - `tools: array of BetaMCPTool`

              - `input_schema: map[unknown]`

              - `name: string`

              - `description: optional string`

        - `context_management: BetaContextManagementResponse or null`

          Context management response.

          Information about context management strategies applied during the request.

          - `applied_edits: array of BetaClearToolUses20250919EditResponse or BetaClearThinking20251015EditResponse`

            List of context management edits that were applied.

            - `BetaClearToolUses20250919EditResponse object`

              - `type: "clear_tool_uses_20250919"`

                The type of context management edit applied.

                default: clear_tool_uses_20250919

              - `cleared_input_tokens: number`

                Number of input tokens cleared by this edit.

                minimum: 0

              - `cleared_tool_uses: number`

                Number of tool uses that were cleared.

                minimum: 0

            - `BetaClearThinking20251015EditResponse object`

              - `type: "clear_thinking_20251015"`

                The type of context management edit applied.

                default: clear_thinking_20251015

              - `cleared_input_tokens: number`

                Number of input tokens cleared by this edit.

                minimum: 0

              - `cleared_thinking_turns: number`

                Number of thinking turns that were cleared.

                minimum: 0

        - `diagnostics: BetaDiagnostics or null`

          Request-level diagnostics. `null` when the request did not supply `diagnostics`, or when it did and no prompt-cache divergence was detected.

          - `cache_miss_reason: BetaCacheMissReason or null`

            Explains why the prompt cache could not fully reuse the prefix from the request identified by `diagnostics.previous_message_id`. `null` means diagnosis is still pending — the response was serialized before the background comparison completed.

            - `BetaCacheMissModelChanged object`

              A `cache_miss_reason` for a request whose `model` or `speed` differs from the previous request's.

              See the [cache diagnostics guide](https://platform.claude.com/docs/en/build-with-claude/cache-diagnostics?sdk=http#cache-miss-reason-types) to learn what to change for each reason.

              - `type: "model_changed"`

                default: model_changed

              - `cache_missed_input_tokens: number`

                Approximate number of input tokens that would have been read from cache had the prefix matched the previous request.

            - `BetaCacheMissSystemChanged object`

              A `cache_miss_reason` for a request whose `system` differs from the previous request's.

              See the [cache diagnostics guide](https://platform.claude.com/docs/en/build-with-claude/cache-diagnostics?sdk=http#cache-miss-reason-types) to learn what to change for each reason.

              - `type: "system_changed"`

                default: system_changed

              - `cache_missed_input_tokens: number`

                Approximate number of input tokens that would have been read from cache had the prefix matched the previous request.

            - `BetaCacheMissToolsChanged object`

              A `cache_miss_reason` for a request whose `tools` differ from the previous request's, for example because tools were added, removed, or reordered.

              See the [cache diagnostics guide](https://platform.claude.com/docs/en/build-with-claude/cache-diagnostics?sdk=http#cache-miss-reason-types) to learn what to change for each reason.

              - `type: "tools_changed"`

                default: tools_changed

              - `cache_missed_input_tokens: number`

                Approximate number of input tokens that would have been read from cache had the prefix matched the previous request.

            - `BetaCacheMissMessagesChanged object`

              A `cache_miss_reason` for a request whose `messages` differ from the previous request's in an earlier entry, instead of only having entries appended. The `model`, `system`, and `tools` match.

              See the [cache diagnostics guide](https://platform.claude.com/docs/en/build-with-claude/cache-diagnostics?sdk=http#cache-miss-reason-types) to learn what to change for each reason.

              - `type: "messages_changed"`

                default: messages_changed

              - `cache_missed_input_tokens: number`

                Approximate number of input tokens that would have been read from cache had the prefix matched the previous request.

            - `BetaCacheMissPreviousMessageNotFound object`

              A `cache_miss_reason` for when the API doesn't have a stored record of the request that `diagnostics.previous_message_id` references.

              This doesn't mean that this request changed.

              See the [cache diagnostics guide](https://platform.claude.com/docs/en/build-with-claude/cache-diagnostics?sdk=http#cache-miss-reason-types) to learn what to change for each reason.

              - `type: "previous_message_not_found"`

                default: previous_message_not_found

            - `BetaCacheMissUnavailable object`

              A `cache_miss_reason` for when the API can't give a diagnosis. The request itself was processed normally.

              This includes a request whose `model`, `system`, and `tools` match the previous request's but whose other prompt-affecting parameters, such as `thinking` or `tool_choice`, differ.

              See the [cache diagnostics guide](https://platform.claude.com/docs/en/build-with-claude/cache-diagnostics?sdk=http#cache-miss-reason-types) to learn what to change for each reason.

              - `type: "unavailable"`

                default: unavailable

        - `model: Model`

          The model that will complete your prompt.

          See [models](https://docs.anthropic.com/en/docs/models-overview) for additional details and options.

        - `role: "assistant"`

          Conversational role of the generated message.

          This will always be `"assistant"`.

          default: assistant

        - `stop_details: BetaStopDetails or null`

          Structured information about why model output stopped.

          This is `null` when the `stop_reason` has no additional detail to report.

          - `BetaRefusalStopDetails object`

            Structured information about a refusal.

            - `type: "refusal"`

              default: refusal

            - `category: "cyber" or "bio" or "frontier_llm" or 3 more or null`

              The policy category that triggered the refusal.

              `null` when the refusal doesn't map to a named category.

              - `"cyber"`

                The request could enable cyber harm, such as malware or exploit development. Benign cybersecurity work can also trigger this category.

              - `"bio"`

                The request could enable biological harm, such as dangerous lab methods. Beneficial life sciences work can also trigger this category.

              - `"frontier_llm"`

                The request may involve work that could speed up frontier AI development. Adjacent AI research work can also trigger this category.

              - `"reasoning_extraction"`

                The request asks the model to reproduce its internal reasoning in the response text. To get reasoning in a structured form instead, use [adaptive thinking](https://platform.claude.com/docs/en/build-with-claude/adaptive-thinking?sdk=http).

              - `"general_harms"`

                The request could be related to an area that was determined as harmful. Benign work might sometimes trigger this category.

              - `"cryptanalysis"`

                The request could help with research aimed at breaking widely used cryptography deployed in real-world systems, including legacy or deprecated schemes, or at solving the math problems that this cryptography relies on. Benign math and cybersecurity work can also trigger this category.

            - `explanation: string or null`

              Human-readable explanation of the refusal.

              This text is not guaranteed to be stable. `null` when no explanation is available for the category.

            - `fallback_credit_token: string or null`

              Opaque code that refunds the cache-miss cost when retrying this refused
              request on the fallback model. Pass it as `fallback_credit_token` on the
              retry request. Expires 5 minutes after the refusal.

              The retry is sent either with the same request body (`system`, `messages`,
              `tools`, and other render-shaping fields), or with the same body plus one
              appended `assistant` message whose content is the partial text (with any
              trailing whitespace stripped from the final text block) and paired
              server-tool blocks from this refusal — which also authorizes that
              appended turn as an assistant-prefill continuation on models that otherwise
              disallow prefill. A token minted mid-server-tool-loop whose partial content
              was continuable may only be redeemed the second way — if a same-body retry
              is rejected with a 400 saying the token must be redeemed by continuing the
              partial response, retry the second way instead. Either way: same workspace,
              same platform; a mismatch is a 400. Resending a token for an already-warm
              prefix is permitted but yields no additional credit.

              `null` when the refused model isn't eligible for a fallback credit.

            - `fallback_has_prefill_claim: boolean or null`

              Whether the accompanying `fallback_credit_token` may be redeemed with the
              appended-assistant retry form. Only set when `fallback_credit_token` is
              present.

              `true`: retry by resending the same request body plus one appended
              `assistant` message whose content is this response's `content` with any
              trailing whitespace stripped from the final text block and unpaired
              `tool_use` blocks omitted (the same appended-turn shape described on
              `fallback_credit_token`), with the token attached. `false`: retry by
              resending the original request body unchanged, with the token attached —
              the appended-assistant form is not available for this refusal (no
              continuable partial content, or the request uses `output_format` or a
              `tool_choice` that forces tool use). One exception: when the request used
              `output_format` or a forced `tool_choice` and the refusal arrived after
              server tools (including MCP connector tools) had already executed, the
              token may not be redeemable by either retry form; if the exact-body retry
              is then rejected with a 400 saying the token must be redeemed by
              continuing the partial response, discard the token and retry without it.

              Advisory: if an appended-assistant retry is rejected with a 400 despite
              `true`, fall back to resending the original request body with the token.

            - `recommended_model: string or null`

              The server's suggested retry target for this refusal. Populated when a fallback attempt could not be made (the fallback model's rate limit was exhausted, or it was overloaded); names the fallback model the caller can retry directly. Null otherwise.

            - `resumption: BetaRefusalStopDetailsResumption or null`

              Whether another model can take over the turn with a token. `null` when the request does not enable `resumption`. When it is set, `fallback_credit_token` and `fallback_has_prefill_claim` are `null`.

              - `BetaResumptionAvailableOnOtherModel object`

                This refusal has a token for another model.

                - `type: "available_on_other_model"`

                  default: available_on_other_model

                - `token: string`

                  Opaque token that lets another model take over the turn. Send the request again with `model` set to a permitted fallback target of the model that refused, without `fallbacks`, and with `resumption` set to `{"type": "enabled", "token": "..."}`, using this value as the token. To continue the turn, end `messages` in all of the complete blocks of the turn. To start again, send none of them. The token expires 5 minutes after the refusal.

              - `BetaResumptionUnavailable object`

                This stop has no token.

                - `type: "unavailable"`

                  default: unavailable

          - `BetaPauseStopDetails object`

            The server paused the turn. The caller continues it by sending the request again with the response's content at the end of `messages` in an `assistant` message. That request also sends the token, or disables `resumption`.

            - `type: "pause_turn"`

              default: pause_turn

            - `resumption: BetaStopDetailsResumption`

              Whether this stop has a token.

              - `BetaResumptionAvailable object`

                This stop has a token.

                - `type: "available"`

                  default: available

                - `token: string`

                  Opaque token that continues the turn. Send the request again with the response's content at the end of `messages` in an `assistant` message, and `resumption` set to `{"type": "enabled", "token": "..."}`, using this value as the token.

                  Store the token and send it back unchanged, within 24 hours. It can be far larger than the rest of the response, and its size and encoding can change.

              - `BetaResumptionUnavailable object`

                This stop has no token.

          - `BetaMaxTokensStopDetails object`

            The response reached `max_tokens`.

            - `type: "max_tokens"`

              default: max_tokens

            - `resumption: BetaStopDetailsResumption`

              Whether this stop has a token.

          - `BetaServerTimeoutStopDetails object`

            The response reached the server timeout.

            - `type: "server_timeout"`

              default: server_timeout

            - `resumption: BetaStopDetailsResumption`

              Whether this stop has a token.

          - `BetaEndTurnStopDetails object`

            The model reached a natural stopping point.

            - `type: "end_turn"`

              default: end_turn

          - `BetaToolUseStopDetails object`

            The model called one or more tools.

            - `type: "tool_use"`

              default: tool_use

          - `BetaStopSequenceStopDetails object`

            The model wrote a stop sequence.

            - `type: "stop_sequence"`

              default: stop_sequence

          - `BetaCompactionStopDetails object`

            The server compacted the conversation.

            - `type: "compaction"`

              default: compaction

          - `BetaModelContextWindowExceededStopDetails object`

            The turn filled the model's context window.

            - `type: "model_context_window_exceeded"`

              default: model_context_window_exceeded

          - `BetaSchemaEnforcementFailedStopDetails object`

            The model's output didn't match your schema.

            - `type: "schema_enforcement_failed"`

              default: schema_enforcement_failed

        - `stop_reason: BetaStopReason or null`

          The reason the response stopped.

          Possible values:

          * `"end_turn"`: The model reached a natural stopping point.
          * `"max_tokens"`: The response reached your `max_tokens` limit or the model's maximum.
          * `"stop_sequence"`: The model generated one of your `stop_sequences`.
          * `"tool_use"`: The model called one or more tools.
          * `"pause_turn"`: The API paused a long-running turn. To continue, send the response back as-is in another request.
          * `"refusal"`: Streaming classifiers intervened to handle a possible policy violation.
          * `"model_context_window_exceeded"`: The model reached its context window limit.
          * `"schema_enforcement_failed"`: The model's output didn't match the schema of your output format or strict tool. Discard the response, and don't run its tool calls.

          This value is null only in the `message_start` event of a streaming response.

          - `"end_turn"`

          - `"max_tokens"`

          - `"stop_sequence"`

          - `"tool_use"`

          - `"pause_turn"`

          - `"server_timeout"`

          - `"compaction"`

          - `"refusal"`

          - `"model_context_window_exceeded"`

          - `"schema_enforcement_failed"`

        - `stop_sequence: string or null`

          Which custom stop sequence was generated, if any.

          This value will be a non-null string if one of your custom stop sequences was generated.

        - `usage: BetaUsage`

          Billing and rate-limit usage.

          Anthropic's API bills and rate-limits by token counts, as tokens represent the underlying cost to our systems.

          Under the hood, the API transforms requests into a format suitable for the model. The model's output then goes through a parsing stage before becoming an API response. As a result, the token counts in `usage` will not match one-to-one with the exact visible content of an API request or response.

          For example, `output_tokens` will be non-zero, even for an empty string response from Claude.

          Total input tokens in a request is the summation of `input_tokens`, `cache_creation_input_tokens`, and `cache_read_input_tokens`.

          - `cache_creation: BetaCacheCreation or null`

            Breakdown of cached tokens by TTL

            - `ephemeral_1h_input_tokens: number`

              The number of input tokens used to create the 1 hour cache entry.

              default: 0, minimum: 0

            - `ephemeral_5m_input_tokens: number`

              The number of input tokens used to create the 5 minute cache entry.

              default: 0, minimum: 0

          - `cache_creation_input_tokens: number or null`

            The number of input tokens used to create the cache entry.

            minimum: 0

          - `cache_read_input_tokens: number or null`

            The number of input tokens read from the cache.

            minimum: 0

          - `fallback_credit: BetaFallbackCreditUsage or null`

            Outcome of the `fallback_credit_token` presented on this request.

            Present on every response to a non-batch request that carried a
            `fallback_credit_token`, in either redemption mode; absent otherwise (batch
            items accept and ignore the token and carry no outcome object).

            - `status: BetaFallbackCreditRedeemed or BetaFallbackCreditNotApplied`

              Whether the fallback-credit reprice was applied to this response's billing.

              A union discriminated on `type`. `redeemed`: the retry is billed as if
              the conversation had been on the retry model all along — including when the
              resulting shift is zero because there was nothing to move. `not_applied`:
              no reprice was applied; the arm's `reason` says why.

              - `BetaFallbackCreditRedeemed object`

                The reprice was applied: the retry is billed as if the conversation
                had been on the retry model all along.

                - `type: "redeemed"`

                  default: redeemed

              - `BetaFallbackCreditNotApplied object`

                No reprice was applied; `reason` says why.

                - `type: "not_applied"`

                  default: not_applied

                - `reason: "body_mismatch" or "continuation_excluded" or "continuation_only" or 9 more`

                  Why the reprice was not applied.

                  A closed enum; additions to the redemption-check vocabulary arrive as
                  deliberate schema updates.

                  - `"body_mismatch"`

                  - `"continuation_excluded"`

                  - `"continuation_only"`

                  - `"expired"`

                  - `"invalid_target_model"`

                  - `"not_enabled"`

                  - `"reprice_unavailable"`

                  - `"temporarily_unavailable"`

                  - `"variant_fields_present"`

                  - `"wrong_organization"`

                  - `"wrong_platform"`

                  - `"wrong_workspace"`

                - `remove_to_redeem: optional array of string or null`

                  Request fields to remove before retrying, so the retry can redeem this
                  token.

                  Present exactly when `reason` is `variant_fields_present` — never null,
                  never an empty array; absent otherwise. Fields are named only from your own request, and only after
                  the sealed variant hash matched. A served best-effort retry has already
                  been billed at normal price; nothing redeems retroactively, but a corrected
                  re-send inside the token's five-minute window can still redeem.

          - `inference_geo: string or null`

            The geographic region where inference was performed for this request.

          - `input_tokens: number`

            The number of input tokens which were used.

            minimum: 0

          - `iterations: BetaIterationsUsage or null`

            Per-iteration token usage breakdown.

            Each entry represents one sampling iteration, with its own input/output token counts and cache statistics, discriminated by `type`. For `message` entries (model sampling iterations, such as the turns of a server-side tool use loop), this allows you to:

            - Calculate the context window size from the last `message` entry
            - Understand token accumulation across server-side tool use loops

            A `compaction` entry reports the token usage of the compaction operation itself — the server-side request that summarizes the context being closed — NOT the size of the context that was compacted away, and its token counts can be much smaller than that closed context (for example, a compaction that closes a ~200k-token context can report only a few thousand tokens). Do not derive the context window size from a `compaction` entry, even when it is the last entry. A `compaction` entry's tokens are not included in the top-level `usage` fields. When an input-token trigger is in effect (the default — 150,000 tokens unless configured otherwise), each `compaction` entry closes a context that had reached at least that threshold, though the context can exceed it by the final iteration's output and tool results.

            - `BetaMessageIterationUsage object`

              Token usage for a sampling iteration.

              - `type: "message"`

                Usage for a sampling iteration

                default: message

              - `cache_creation: BetaCacheCreation or null`

                Breakdown of cached tokens by TTL

              - `cache_creation_input_tokens: number`

                The number of input tokens used to create the cache entry.

                default: 0, minimum: 0

              - `cache_read_input_tokens: number`

                The number of input tokens read from the cache.

                default: 0, minimum: 0

              - `input_tokens: number`

                The number of input tokens which were used.

                minimum: 0

              - `model: Model or null`

                The model that will complete your prompt.

                See [models](https://docs.anthropic.com/en/docs/models-overview) for additional details and options.

              - `output_tokens: number`

                The number of output tokens which were used.

                minimum: 0

            - `BetaCompactionIterationUsage object`

              Token usage for a compaction iteration.

              - `type: "compaction"`

                Usage for a compaction iteration

                default: compaction

              - `cache_creation: BetaCacheCreation or null`

                Breakdown of cached tokens by TTL

              - `cache_creation_input_tokens: number`

                The number of input tokens used to create the cache entry.

                default: 0, minimum: 0

              - `cache_read_input_tokens: number`

                The number of input tokens read from the cache.

                default: 0, minimum: 0

              - `input_tokens: number`

                The number of input tokens which were used.

                minimum: 0

              - `output_tokens: number`

                The number of output tokens which were used.

                minimum: 0

            - `BetaAdvisorMessageIterationUsage object`

              Token usage for an advisor sub-inference iteration.

              - `type: "advisor_message"`

                Usage for an advisor sub-inference iteration

                default: advisor_message

              - `cache_creation: BetaCacheCreation or null`

                Breakdown of cached tokens by TTL

              - `cache_creation_input_tokens: number`

                The number of input tokens used to create the cache entry.

                default: 0, minimum: 0

              - `cache_read_input_tokens: number`

                The number of input tokens read from the cache.

                default: 0, minimum: 0

              - `input_tokens: number`

                The number of input tokens which were used.

                minimum: 0

              - `model: Model`

                The model that will complete your prompt.

                See [models](https://docs.anthropic.com/en/docs/models-overview) for additional details and options.

              - `output_tokens: number`

                The number of output tokens which were used.

                minimum: 0

            - `BetaFallbackMessageIterationUsage object`

              Token usage for the fallback-model attempt of a server-side fallback request.

              The terminal entry of a fallback-served turn: when a fallback hop's
              output is the returned message, the entry for the iteration that
              completed it carries this type in place of `message`. A declined hop
              and the serving hop's earlier tool-loop iterations produce `message`
              entries. Whether a fallback model served the response is signalled by
              the presence of this entry in `usage.iterations`.

              - `type: "fallback_message"`

                Usage for the fallback-model attempt that served the response

                default: fallback_message

              - `cache_creation: BetaCacheCreation or null`

                Breakdown of cached tokens by TTL

              - `cache_creation_input_tokens: number`

                The number of input tokens used to create the cache entry.

                default: 0, minimum: 0

              - `cache_read_input_tokens: number`

                The number of input tokens read from the cache.

                default: 0, minimum: 0

              - `input_tokens: number`

                The number of input tokens which were used.

                minimum: 0

              - `model: Model`

                The model that will complete your prompt.

                See [models](https://docs.anthropic.com/en/docs/models-overview) for additional details and options.

              - `output_tokens: number`

                The number of output tokens which were used.

                minimum: 0

          - `output_tokens: number`

            The number of output tokens which were used.

            minimum: 0

          - `output_tokens_details: BetaOutputTokensDetails or null`

            Breakdown of output tokens by category.

            `output_tokens` remains the inclusive, authoritative total used for billing.
            This object provides a read-only decomposition for observability — for example,
            how many of the billed output tokens were spent on internal reasoning that may
            have been summarized before being returned to you.

            - `thinking_tokens: number`

              Number of output tokens the model generated as internal reasoning, including
              the thinking-block delimiter tokens.

              Reflects the raw reasoning the model produced, not the (possibly shorter)
              summarized thinking text returned in the response body. It may differ from the model's exact
              generation count by a small number of tokens. Always ≤ `output_tokens`;
              `output_tokens - thinking_tokens` approximates the non-reasoning output.

              default: 0, minimum: 0

          - `server_tool_use: BetaServerToolUsage or null`

            The number of server tool requests.

            - `web_fetch_requests: number`

              The number of web fetch tool requests.

              default: 0, minimum: 0

            - `web_search_requests: number`

              The number of web search tool requests.

              default: 0, minimum: 0

          - `service_tier: "standard" or "priority" or "batch" or null`

            If the request used the priority, standard, or batch tier.

            - `"standard"`

            - `"priority"`

            - `"batch"`

          - `speed: "standard" or "fast" or null`

            The inference speed mode used for this request.

            - `"standard"`

            - `"fast"`

        - `incomplete_content: optional array of BetaIncompleteContentBlock`

          The block that was left out of `content` because the response stopped before the block finished. `[]` when no block was left out or the block is not shown, and in `message_start`: a streaming client builds the list from the block that closes with `incomplete: true`. Do not send an item back in a request.

          - `BetaIncompleteTextBlock object`

            - `type: "incomplete_text"`

              default: incomplete_text

            - `citations: array of BetaTextCitation or null`

              - `BetaCitationCharLocation object`

              - `BetaCitationPageLocation object`

              - `BetaCitationContentBlockLocation object`

              - `BetaCitationsWebSearchResultLocation object`

              - `BetaCitationSearchResultLocation object`

            - `text: string`

          - `BetaIncompleteThinkingBlock object`

            - `type: "incomplete_thinking"`

              default: incomplete_thinking

            - `thinking: string`

          - `BetaIncompleteToolUseBlock object`

            - `type: "incomplete_tool_use"`

              default: incomplete_tool_use

            - `name: string`

            - `partial_json: string`

              The input so far. It can be empty, and it can be invalid JSON.

            - `tool_use_id: string`

            - `toolset_name: string or null`

            - `caller: optional BetaToolUseCaller`

              Which party invoked the tool call: the model directly, or a server tool on its behalf.

              - `BetaDirectCaller object`

                Tool invocation directly from the model.

              - `BetaServerToolCaller object`

                Tool invocation generated by a server-side tool.

              - `BetaServerToolCaller20260120 object`

          - `BetaIncompleteServerToolUseBlock object`

            - `type: "incomplete_server_tool_use"`

              default: incomplete_server_tool_use

            - `name: string`

            - `partial_json: string`

              The input so far. It can be empty, and it can be invalid JSON.

            - `tool_use_id: string`

            - `caller: optional BetaToolUseCaller`

              Which party invoked the tool call: the model directly, or a server tool on its behalf.

          - `BetaIncompleteMCPToolUseBlock object`

            - `type: "incomplete_mcp_tool_use"`

              default: incomplete_mcp_tool_use

            - `name: string`

            - `partial_json: string`

              The input so far. It can be empty, and it can be invalid JSON.

            - `server_name: string`

            - `tool_use_id: string`

        - `input_transformations: optional array of BetaInputTransformation or null`

          Changes the API made to the request's input before showing it to the model,
          and blocks that failed a binding check but were left unchanged: one entry per
          block, in request order. Two entry types today. `thinking_dropped` — a
          `thinking`, `redacted_thinking` or `connector_text` block from the request's
          `messages` that was removed from the prompt instead of being shown to the
          model because it failed a binding check. `thinking_mismatch_allowed` — a
          `thinking` or `redacted_thinking` block that failed the conversation check
          (the conversation before it differs from the one it was created in, or it
          carries no record of one on a model that requires it) and was shown to the
          model all the same, because that check is not enforced for this request.
          More entry types may be added over time; ignore types you do not recognize.

          Requires `anthropic-beta: thinking-binding-controls-2026-08-01`. With this
          header, models that support extended thinking always return this array, even
          if it's empty (`[]`). Without the header, the API can still remove blocks but
          won't report them. Removed blocks don't count toward `usage.input_tokens`;
          blocks left in place do. When streaming, the array arrives in `message_start`.
          If a `message_delta` event sends the array again, use the last copy. After a
          mid-stream server-side model fallback, that copy lists the entries for the
          model that served the response.

          - `BetaThinkingDroppedInputTransformation object`

            - `type: "thinking_dropped"`

              Always `thinking_dropped` for this entry type.

              default: thinking_dropped

            - `path: string`

              Where the removed block was in your request, as `messages.{i}.content.{j}`:
              `i` indexes the `messages` array you sent and `j` that message's `content`
              array — the same form error messages use.

            - `reason: "model_binding_mismatch" or "prefix_binding_mismatch" or "organization_binding_mismatch" or "end_user_binding_mismatch"`

              Which binding check removed the block: `model_binding_mismatch` — it was
              created by a model whose reasoning the requested model may not read;
              `prefix_binding_mismatch` — the conversation before it differs from the
              conversation it was created in (the rest of that turn's consecutive thinking
              blocks are removed with it, each with this reason);
              `organization_binding_mismatch` — it was created under a different
              organization (an Anthropic organization, AWS account or Google Cloud project)
              and this organization is not one of its additional organizations;
              `end_user_binding_mismatch` — it was created for a different end user, or
              was removed by the consumer-organization binding. A block that would fail
              several checks reports one reason, in this order of precedence:
              `organization_binding_mismatch`, `end_user_binding_mismatch`,
              `model_binding_mismatch`, `prefix_binding_mismatch`.

              - `"model_binding_mismatch"`

              - `"prefix_binding_mismatch"`

              - `"organization_binding_mismatch"`

              - `"end_user_binding_mismatch"`

          - `BetaThinkingMismatchAllowedInputTransformation object`

            - `type: "thinking_mismatch_allowed"`

              Always `thinking_mismatch_allowed` for this entry type.

              default: thinking_mismatch_allowed

            - `path: string`

              Where the block is in your request, as `messages.{i}.content.{j}`:
              `i` indexes the `messages` array you sent and `j` that message's `content`
              array — the same form error messages use.

            - `reason: "model_binding_mismatch" or "prefix_binding_mismatch" or "organization_binding_mismatch" or "end_user_binding_mismatch"`

              Which binding check the block failed; the block was shown to the model all
              the same. Always `prefix_binding_mismatch` today — the conversation before
              the block differs from the conversation it was created in, or the block
              carries no record of one on a model that requires it. Were the check
              enforced for this request, the block would have been removed or the request
              rejected (`thinking.block_binding.prefix_mismatch_behavior`). A removal also
              takes the rest of that turn's consecutive thinking blocks, whereas here each
              block is checked on its own, so `thinking_mismatch_allowed` entries are a
              lower bound on what enforcement would remove.

              - `"model_binding_mismatch"`

              - `"prefix_binding_mismatch"`

              - `"organization_binding_mismatch"`

              - `"end_user_binding_mismatch"`

    - `BetaMessageBatchErroredResult object`

      - `type: "errored"`

        default: errored

      - `error: BetaErrorResponse`

        - `type: "error"`

          default: error

        - `error: BetaErrorObject`

          - `BetaInvalidRequestErrorObject object`

            - `type: "invalid_request_error"`

              The broad category of the error.

              default: invalid_request_error

            - `message: string`

              A human-readable explanation of the error. Its wording can change, so don't match on it.

              default: Invalid request

          - `BetaAuthenticationErrorObject object`

            - `type: "authentication_error"`

              The broad category of the error.

              default: authentication_error

            - `message: string`

              A human-readable explanation of the error. Its wording can change, so don't match on it.

              default: Authentication error

          - `BetaBillingErrorObject object`

            - `type: "billing_error"`

              The broad category of the error.

              default: billing_error

            - `message: string`

              A human-readable explanation of the error. Its wording can change, so don't match on it.

              default: Billing error

          - `BetaPermissionErrorObject object`

            - `type: "permission_error"`

              The broad category of the error.

              default: permission_error

            - `message: string`

              A human-readable explanation of the error. Its wording can change, so don't match on it.

              default: Permission denied

          - `BetaNotFoundErrorObject object`

            - `type: "not_found_error"`

              The broad category of the error.

              default: not_found_error

            - `message: string`

              A human-readable explanation of the error. Its wording can change, so don't match on it.

              default: Not found

          - `BetaRateLimitErrorObject object`

            - `type: "rate_limit_error"`

              The broad category of the error.

              default: rate_limit_error

            - `message: string`

              A human-readable explanation of the error. Its wording can change, so don't match on it.

              default: Rate limited

          - `BetaGatewayTimeoutErrorObject object`

            - `type: "timeout_error"`

              The broad category of the error.

              default: timeout_error

            - `message: string`

              A human-readable explanation of the error. Its wording can change, so don't match on it.

              default: Request timeout

          - `BetaAPIErrorObject object`

            - `type: "api_error"`

              The broad category of the error.

              default: api_error

            - `message: string`

              A human-readable explanation of the error. Its wording can change, so don't match on it.

              default: Internal server error

          - `BetaOverloadedErrorObject object`

            - `type: "overloaded_error"`

              The broad category of the error.

              default: overloaded_error

            - `message: string`

              A human-readable explanation of the error. Its wording can change, so don't match on it.

              default: Overloaded

        - `request_id: string or null`

    - `BetaMessageBatchCanceledResult object`

      - `type: "canceled"`

        default: canceled

    - `BetaMessageBatchExpiredResult object`

      - `type: "expired"`

        default: expired

### Beta Message Batch Request Counts

- `BetaMessageBatchRequestCounts object`

  - `canceled: number`

    Number of requests in the Message Batch that have been canceled.

    This is zero until processing of the entire Message Batch has ended.

    default: 0

  - `errored: number`

    Number of requests in the Message Batch that encountered an error.

    This is zero until processing of the entire Message Batch has ended.

    default: 0

  - `expired: number`

    Number of requests in the Message Batch that have expired.

    This is zero until processing of the entire Message Batch has ended.

    default: 0

  - `processing: number`

    Number of requests in the Message Batch that are processing.

    default: 0

  - `succeeded: number`

    Number of requests in the Message Batch that have completed successfully.

    This is zero until processing of the entire Message Batch has ended.

    default: 0

### Beta Message Batch Result

- `BetaMessageBatchResult = BetaMessageBatchSucceededResult or BetaMessageBatchErroredResult or BetaMessageBatchCanceledResult or BetaMessageBatchExpiredResult`

  Processing result for this request.

  Contains a Message output if processing was successful, an error response if processing failed, or the reason why processing was not attempted, such as cancellation or expiration.

  - `BetaMessageBatchSucceededResult object`

    - `type: "succeeded"`

      default: succeeded

    - `message: BetaMessage`

      - `type: "message"`

        Object type.

        For Messages, this is always `"message"`.

        default: message

      - `id: string`

        Unique object identifier.

        The format and length of IDs may change over time.

      - `container: BetaContainer or null`

        Information about the container used in this request.

        This will be non-null if a container tool (e.g. code execution) was used.

        - `id: string`

          Identifier for the container used in this request

        - `expires_at: string`

          The time at which the container will expire.

          format: date-time

        - `skills: array of BetaContainerSkill or null`

          Skills loaded in the container

          - `type: "anthropic" or "custom"`

            Type of skill - either 'anthropic' (built-in) or 'custom' (user-defined)

            - `"anthropic"`

            - `"custom"`

          - `skill_id: string`

            Skill ID

            minLength: 1, maxLength: 64

          - `version: string`

            The resolved version: a skill version ID for custom skills.

            minLength: 1, maxLength: 64

      - `content: array of BetaContentBlock`

        Content generated by the model.

        This is an array of content blocks, each of which has a `type` that determines its shape.

        Example:

        ```json
        [{"type": "text", "text": "Hi, I'm Claude."}]
        ```

        If the request input `messages` ended with an `assistant` turn, then the response `content` will continue directly from that last turn. You can use this to constrain the model's output.

        For example, if the input `messages` were:

        ```json
        [
          {"role": "user", "content": "What's the Greek name for Sun? (A) Sol (B) Helios (C) Sun"},
          {"role": "assistant", "content": "The best answer is ("}
        ]
        ```

        Then the response `content` might be:

        ```json
        [{"type": "text", "text": "B)"}]
        ```

        - `BetaTextBlock object`

          - `type: "text"`

            default: text

          - `citations: array of BetaTextCitation or null`

            Citations supporting the text block.

            The type of citation returned will depend on the type of document being cited. Citing a PDF results in `page_location`, plain text results in `char_location`, and content document results in `content_block_location`.

            - `BetaCitationCharLocation object`

              - `type: "char_location"`

                default: char_location

              - `cited_text: string`

              - `document_index: number`

                minimum: 0

              - `document_title: string or null`

              - `end_char_index: number`

              - `file_id: string or null`

              - `start_char_index: number`

                minimum: 0

            - `BetaCitationPageLocation object`

              - `type: "page_location"`

                default: page_location

              - `cited_text: string`

              - `document_index: number`

                minimum: 0

              - `document_title: string or null`

              - `end_page_number: number`

              - `file_id: string or null`

              - `start_page_number: number`

                minimum: 1

            - `BetaCitationContentBlockLocation object`

              - `type: "content_block_location"`

                default: content_block_location

              - `cited_text: string`

                The full text of the cited block range, concatenated.

                Always equals the contents of `content[start_block_index:end_block_index]` joined together. The text block is the minimal citable unit; this field is never a substring of a single block. Not counted toward output tokens, and not counted toward input tokens when sent back in subsequent turns.

              - `document_index: number`

                minimum: 0

              - `document_title: string or null`

              - `end_block_index: number`

                Exclusive 0-based end index of the cited block range in the source's `content` array.

                Always greater than `start_block_index`; a single-block citation has `end_block_index = start_block_index + 1`.

              - `file_id: string or null`

              - `start_block_index: number`

                0-based index of the first cited block in the source's `content` array.

                minimum: 0

            - `BetaCitationsWebSearchResultLocation object`

              - `type: "web_search_result_location"`

                default: web_search_result_location

              - `cited_text: string`

              - `encrypted_index: string`

              - `title: string or null`

                maxLength: 512

              - `url: string`

            - `BetaCitationSearchResultLocation object`

              - `type: "search_result_location"`

                default: search_result_location

              - `cited_text: string`

                The full text of the cited block range, concatenated.

                Always equals the contents of `content[start_block_index:end_block_index]` joined together. The text block is the minimal citable unit; this field is never a substring of a single block. Not counted toward output tokens, and not counted toward input tokens when sent back in subsequent turns.

              - `end_block_index: number`

                Exclusive 0-based end index of the cited block range in the source's `content` array.

                Always greater than `start_block_index`; a single-block citation has `end_block_index = start_block_index + 1`.

              - `search_result_index: number`

                0-based index of the cited search result among all `search_result` content blocks in the request, in the order they appear across messages and tool results.

                Counted separately from `document_index`; server-side web search results are not included in this count.

                minimum: 0

              - `source: string`

              - `start_block_index: number`

                0-based index of the first cited block in the source's `content` array.

                minimum: 0

              - `title: string or null`

          - `text: string`

        - `BetaThinkingBlock object`

          - `type: "thinking"`

            default: thinking

          - `signature: string`

            A value used to verify that this thinking block was generated by Claude when it is passed back to the API.

            This is an opaque field and should not be interpreted or parsed. When passing thinking blocks back to the API (required when using tools with extended thinking), pass them back exactly as received, with this field intact.

            See [extended thinking](https://platform.claude.com/docs/en/build-with-claude/extended-thinking?sdk=http) for details.

          - `thinking: string`

            The text of Claude's thinking process for this block.

        - `BetaRedactedThinkingBlock object`

          - `type: "redacted_thinking"`

            default: redacted_thinking

          - `data: string`

            The contents of this redacted thinking block, returned when portions of the model's thinking were safety-redacted. This field is opaque and encrypted, with no readable content.

            Pass `redacted_thinking` blocks back to the API unchanged when continuing a multi-turn conversation.

            See [extended thinking](https://platform.claude.com/docs/en/build-with-claude/extended-thinking?sdk=http#redacted-thinking-blocks) for details.

        - `BetaToolUseBlock object`

          - `type: "tool_use"`

            default: tool_use

          - `id: string`

            pattern: ^[a-zA-Z0-9_-]+$

          - `input: map[unknown]`

          - `name: string`

            minLength: 1

          - `caller: optional BetaDirectCaller or BetaServerToolCaller or BetaServerToolCaller20260120`

            - `BetaDirectCaller object`

              Tool invocation directly from the model.

              - `type: "direct"`

            - `BetaServerToolCaller object`

              Tool invocation generated by a server-side tool.

              - `type: "code_execution_20250825"`

              - `tool_id: string`

                pattern: ^srvtoolu_[a-zA-Z0-9_]+$

            - `BetaServerToolCaller20260120 object`

              - `type: "code_execution_20260120"`

              - `tool_id: string`

                pattern: ^srvtoolu_[a-zA-Z0-9_]+$

          - `toolset_name: optional string or null`

            For a toolset member tool_use, the toolset family.

            minLength: 1, maxLength: 64, pattern: ^[a-zA-Z0-9_-]+$

        - `BetaServerToolUseBlock object`

          - `type: "server_tool_use"`

            default: server_tool_use

          - `id: string`

            pattern: ^srvtoolu_[a-zA-Z0-9_]+$

          - `input: map[unknown]`

          - `name: "advisor" or "web_search" or "web_fetch" or 5 more`

            - `"advisor"`

            - `"web_search"`

            - `"web_fetch"`

            - `"code_execution"`

            - `"bash_code_execution"`

            - `"text_editor_code_execution"`

            - `"tool_search_tool_regex"`

            - `"tool_search_tool_bm25"`

          - `caller: optional BetaDirectCaller or BetaServerToolCaller or BetaServerToolCaller20260120`

            - `BetaDirectCaller object`

              Tool invocation directly from the model.

            - `BetaServerToolCaller object`

              Tool invocation generated by a server-side tool.

            - `BetaServerToolCaller20260120 object`

        - `BetaWebSearchToolResultBlock object`

          - `type: "web_search_tool_result"`

            default: web_search_tool_result

          - `content: BetaWebSearchToolResultBlockContent`

            - `BetaWebSearchToolResultErrorObject object`

              - `type: "web_search_tool_result_error"`

                default: web_search_tool_result_error

              - `error_code: BetaWebSearchToolResultErrorCode`

                - `"invalid_tool_input"`

                - `"unavailable"`

                - `"max_uses_exceeded"`

                - `"too_many_requests"`

                - `"query_too_long"`

                - `"request_too_large"`

            - `array of BetaWebSearchResultBlock`

              - `type: "web_search_result"`

                default: web_search_result

              - `encrypted_content: string`

              - `page_age: string or null`

              - `title: string`

              - `url: string`

          - `tool_use_id: string`

            pattern: ^srvtoolu_[a-zA-Z0-9_]+$

          - `caller: optional BetaDirectCaller or BetaServerToolCaller or BetaServerToolCaller20260120`

            - `BetaDirectCaller object`

              Tool invocation directly from the model.

            - `BetaServerToolCaller object`

              Tool invocation generated by a server-side tool.

            - `BetaServerToolCaller20260120 object`

        - `BetaWebFetchToolResultBlock object`

          - `type: "web_fetch_tool_result"`

            default: web_fetch_tool_result

          - `content: BetaWebFetchToolResultErrorBlock or BetaWebFetchBlock`

            - `BetaWebFetchToolResultErrorBlock object`

              - `type: "web_fetch_tool_result_error"`

                default: web_fetch_tool_result_error

              - `error_code: BetaWebFetchToolResultErrorCode`

                - `"invalid_tool_input"`

                - `"url_too_long"`

                - `"url_not_allowed"`

                - `"url_not_in_prior_context"`

                - `"url_not_accessible"`

                - `"unsupported_content_type"`

                - `"too_many_requests"`

                - `"max_uses_exceeded"`

                - `"unavailable"`

                - `"content_too_large"`

            - `BetaWebFetchBlock object`

              - `type: "web_fetch_result"`

                default: web_fetch_result

              - `content: BetaDocumentBlock`

                - `type: "document"`

                  default: document

                - `citations: BetaCitationConfig or null`

                  Citation configuration for the document

                  - `enabled: boolean`

                    default: false

                - `source: BetaBase64PDFSource or BetaPlainTextSource`

                  - `BetaBase64PDFSource object`

                    - `type: "base64"`

                    - `data: string`

                      format: byte

                    - `media_type: "application/pdf"`

                  - `BetaPlainTextSource object`

                    - `type: "text"`

                    - `data: string`

                    - `media_type: "text/plain"`

                - `title: string or null`

                  The title of the document

              - `retrieved_at: string or null`

                ISO 8601 timestamp when the content was retrieved

              - `url: string`

                Fetched content URL

          - `tool_use_id: string`

            pattern: ^srvtoolu_[a-zA-Z0-9_]+$

          - `caller: optional BetaDirectCaller or BetaServerToolCaller or BetaServerToolCaller20260120`

            - `BetaDirectCaller object`

              Tool invocation directly from the model.

            - `BetaServerToolCaller object`

              Tool invocation generated by a server-side tool.

            - `BetaServerToolCaller20260120 object`

        - `BetaAdvisorToolResultBlock object`

          - `type: "advisor_tool_result"`

            default: advisor_tool_result

          - `content: BetaAdvisorToolResultErrorObject or BetaAdvisorResultBlock or BetaAdvisorRedactedResultBlock`

            - `BetaAdvisorToolResultErrorObject object`

              - `type: "advisor_tool_result_error"`

                default: advisor_tool_result_error

              - `error_code: "max_uses_exceeded" or "prompt_too_long" or "too_many_requests" or 4 more`

                - `"max_uses_exceeded"`

                - `"prompt_too_long"`

                - `"too_many_requests"`

                - `"overloaded"`

                - `"unavailable"`

                - `"execution_time_exceeded"`

                - `"model_not_found"`

            - `BetaAdvisorResultBlock object`

              - `type: "advisor_result"`

                default: advisor_result

              - `stop_reason: string or null`

                The advisor sub-inference's stop reason (same values as the top-level message `stop_reason`). `max_tokens` indicates the advisor's output was truncated at the tool's `max_tokens` value or the advisor model's policy cap.

              - `text: string`

            - `BetaAdvisorRedactedResultBlock object`

              - `type: "advisor_redacted_result"`

                default: advisor_redacted_result

              - `encrypted_content: string`

                Opaque blob containing the advisor's output. Round-trip verbatim; do not inspect or modify.

              - `stop_reason: string or null`

                The advisor sub-inference's stop reason (same values as the top-level message `stop_reason`).

          - `tool_use_id: string`

            pattern: ^srvtoolu_[a-zA-Z0-9_]+$

        - `BetaCodeExecutionToolResultBlock object`

          - `type: "code_execution_tool_result"`

            default: code_execution_tool_result

          - `content: BetaCodeExecutionToolResultBlockContent`

            - `BetaCodeExecutionToolResultErrorObject object`

              - `type: "code_execution_tool_result_error"`

                default: code_execution_tool_result_error

              - `error_code: BetaCodeExecutionToolResultErrorCode`

                - `"invalid_tool_input"`

                - `"unavailable"`

                - `"too_many_requests"`

                - `"execution_time_exceeded"`

            - `BetaCodeExecutionResultBlock object`

              - `type: "code_execution_result"`

                default: code_execution_result

              - `content: array of BetaCodeExecutionOutputBlock`

                - `type: "code_execution_output"`

                  default: code_execution_output

                - `file_id: string`

              - `return_code: number`

              - `stderr: string`

              - `stdout: string`

            - `BetaEncryptedCodeExecutionResultBlock object`

              The output and exit code of Python code that Claude ran with the code execution tool, with standard output in encrypted form.

              The API returns this block in place of `code_execution_result` when the code called the web search tool.

              See the [programmatic tool calling guide](https://platform.claude.com/docs/en/agents-and-tools/tool-use/programmatic-tool-calling?sdk=http) to learn more about programmatic tool calling.

              - `type: "encrypted_code_execution_result"`

                default: encrypted_code_execution_result

              - `content: array of BetaCodeExecutionOutputBlock`

                - `type: "code_execution_output"`

                  default: code_execution_output

                - `file_id: string`

              - `encrypted_stdout: string`

              - `return_code: number`

              - `stderr: string`

          - `tool_use_id: string`

            pattern: ^srvtoolu_[a-zA-Z0-9_]+$

        - `BetaBashCodeExecutionToolResultBlock object`

          - `type: "bash_code_execution_tool_result"`

            default: bash_code_execution_tool_result

          - `content: BetaBashCodeExecutionToolResultErrorObject or BetaBashCodeExecutionResultBlock`

            - `BetaBashCodeExecutionToolResultErrorObject object`

              - `type: "bash_code_execution_tool_result_error"`

                default: bash_code_execution_tool_result_error

              - `error_code: "invalid_tool_input" or "unavailable" or "too_many_requests" or 2 more`

                - `"invalid_tool_input"`

                - `"unavailable"`

                - `"too_many_requests"`

                - `"execution_time_exceeded"`

                - `"output_file_too_large"`

            - `BetaBashCodeExecutionResultBlock object`

              - `type: "bash_code_execution_result"`

                default: bash_code_execution_result

              - `content: array of BetaBashCodeExecutionOutputBlock`

                - `type: "bash_code_execution_output"`

                  default: bash_code_execution_output

                - `file_id: string`

              - `return_code: number`

              - `stderr: string`

              - `stdout: string`

          - `tool_use_id: string`

            pattern: ^srvtoolu_[a-zA-Z0-9_]+$

        - `BetaTextEditorCodeExecutionToolResultBlock object`

          - `type: "text_editor_code_execution_tool_result"`

            default: text_editor_code_execution_tool_result

          - `content: BetaTextEditorCodeExecutionToolResultErrorObject or BetaTextEditorCodeExecutionViewResultBlock or BetaTextEditorCodeExecutionCreateResultBlock or BetaTextEditorCodeExecutionStrReplaceResultBlock`

            - `BetaTextEditorCodeExecutionToolResultErrorObject object`

              - `type: "text_editor_code_execution_tool_result_error"`

                default: text_editor_code_execution_tool_result_error

              - `error_code: "invalid_tool_input" or "unavailable" or "too_many_requests" or 2 more`

                - `"invalid_tool_input"`

                - `"unavailable"`

                - `"too_many_requests"`

                - `"execution_time_exceeded"`

                - `"file_not_found"`

              - `error_message: string or null`

            - `BetaTextEditorCodeExecutionViewResultBlock object`

              - `type: "text_editor_code_execution_view_result"`

                default: text_editor_code_execution_view_result

              - `content: string`

              - `file_type: "text" or "image" or "pdf"`

                - `"text"`

                - `"image"`

                - `"pdf"`

              - `num_lines: number or null`

              - `start_line: number or null`

              - `total_lines: number or null`

            - `BetaTextEditorCodeExecutionCreateResultBlock object`

              - `type: "text_editor_code_execution_create_result"`

                default: text_editor_code_execution_create_result

              - `is_file_update: boolean`

            - `BetaTextEditorCodeExecutionStrReplaceResultBlock object`

              - `type: "text_editor_code_execution_str_replace_result"`

                default: text_editor_code_execution_str_replace_result

              - `lines: array of string or null`

              - `new_lines: number or null`

              - `new_start: number or null`

              - `old_lines: number or null`

              - `old_start: number or null`

          - `tool_use_id: string`

            pattern: ^srvtoolu_[a-zA-Z0-9_]+$

        - `BetaToolSearchToolResultBlock object`

          - `type: "tool_search_tool_result"`

            default: tool_search_tool_result

          - `content: BetaToolSearchToolResultErrorObject or BetaToolSearchToolSearchResultBlock`

            - `BetaToolSearchToolResultErrorObject object`

              - `type: "tool_search_tool_result_error"`

                default: tool_search_tool_result_error

              - `error_code: "invalid_tool_input" or "unavailable" or "too_many_requests" or "execution_time_exceeded"`

                - `"invalid_tool_input"`

                - `"unavailable"`

                - `"too_many_requests"`

                - `"execution_time_exceeded"`

              - `error_message: string or null`

            - `BetaToolSearchToolSearchResultBlock object`

              - `type: "tool_search_tool_search_result"`

                default: tool_search_tool_search_result

              - `tool_references: array of BetaToolReferenceBlock`

                - `type: "tool_reference"`

                  default: tool_reference

                - `tool_name: string`

                  minLength: 1, maxLength: 256, pattern: ^[a-zA-Z0-9_-]{1,256}$

          - `tool_use_id: string`

            pattern: ^srvtoolu_[a-zA-Z0-9_]+$

        - `BetaMCPToolUseBlock object`

          - `type: "mcp_tool_use"`

            default: mcp_tool_use

          - `id: string`

            pattern: ^[a-zA-Z0-9_-]+$

          - `input: map[unknown]`

          - `name: string`

            The name of the MCP tool

          - `server_name: string`

            The name of the MCP server

        - `BetaMCPToolResultBlock object`

          - `type: "mcp_tool_result"`

            default: mcp_tool_result

          - `content: string or array of BetaMCPToolResultContent`

            - `string`

            - `BetaMCPToolResultBlockContent = array of BetaMCPToolResultContent`

              - `BetaTextBlock object`

              - `BetaMCPToolResultImageBlock object`

                An image that an MCP tool returned. A `text` block takes the place of an image that is left out.

                - `type: "image"`

                  default: image

                - `source: BetaBase64ImageSource`

                  The image's media type and base64 data.

                  - `BetaBase64ImageSource object`

                    - `type: "base64"`

                    - `data: string`

                      format: byte

                    - `media_type: "image/jpeg" or "image/png" or "image/gif" or "image/webp"`

                      - `"image/jpeg"`

                      - `"image/png"`

                      - `"image/gif"`

                      - `"image/webp"`

          - `is_error: boolean`

            default: false

          - `tool_use_id: string`

            pattern: ^[a-zA-Z0-9_-]+$

        - `BetaContainerUploadBlock object`

          Response model for a file uploaded to the container.

          - `type: "container_upload"`

            default: container_upload

          - `file_id: string`

        - `BetaCompactionBlock object`

          A summary that stands in for the messages it summarizes.

          A block that carries a `signature` (the compact-2026-09-04 beta) never has
          null content. A block without a `signature` has null content when no
          summary was produced. A block with null content can be sent back as
          returned, and the server ignores it.

          - `type: "compaction"`

            default: compaction

          - `content: string or null`

            The summary text, or null when no summary was produced. Never null on a block that carries a `signature`.

          - `encrypted_content: string or null`

            Opaque metadata from prior compaction, to be round-tripped verbatim

          - `signature: optional string or null`

            Signature over the summary, to be sent back with the block verbatim

          - `tool_changes: optional array of BetaResponseToolAdditionBlock or BetaResponseToolRemovalBlock or null`

            Under compact-2026-09-04, the `tool_addition` and `tool_removal` blocks that take the request's `tools` to the tool set in effect when the summarized messages end. Absent, never `[]`, when those messages held no tool block or the server did not record the changes. The request's `tools` then apply after the summary, and a caller that still needs the changes sends them itself in a `role: "system"` message after the block. Send the block back unchanged. `null` and `[]` sent back mean absent.

            - `BetaResponseToolAdditionBlock object`

              An entry of a `compaction` block's `tool_changes`: a tool the
              compacted range made available, as a reference to a `tools` entry or
              MCP toolset, or as the tool definition in effect at the end of the
              range, by value. Send it back unchanged.

              - `type: "tool_addition"`

                default: tool_addition

              - `tool: BetaResponseToolChangeToolReference or BetaResponseToolChangeMCPToolReference or BetaResponseToolChangeMCPToolsetReference or BetaToolChangeToolDefinition`

                The tool made available: a reference to a `tools` entry or MCP toolset, or a `tool_definition` carrying the definition by value.

                - `BetaResponseToolChangeToolReference object`

                  Reference to a single tool, by the name the model uses to call it, as
                  a `compaction` block's `tool_changes` entry reports it: a tool
                  declared in `tools` or defined by an earlier `tool_addition` block.
                  Send it back unchanged with the block.

                  - `type: "tool_reference"`

                    default: tool_reference

                  - `name: string`

                - `BetaResponseToolChangeMCPToolReference object`

                  Reference to a single MCP tool, by its server and its name on that
                  server, as a `compaction` block's `tool_changes` entry reports it.
                  Send it back unchanged with the block.

                  - `type: "mcp_tool_reference"`

                    default: mcp_tool_reference

                  - `name: string`

                  - `server_name: string`

                - `BetaResponseToolChangeMCPToolsetReference object`

                  Reference to every tool in the named MCP server's toolset, as a
                  `compaction` block's `tool_changes` entry reports it. Send it back
                  unchanged with the block.

                  - `type: "mcp_toolset_reference"`

                    default: mcp_toolset_reference

                  - `server_name: string`

                - `BetaToolChangeToolDefinition object`

                  A tool defined by value, as a `compaction` block's `tool_changes` entry
                  reports it: `definition` is the tool's definition as it was sent, in the
                  form of a `tools` entry, without `cache_control`. Send it back unchanged
                  with the block.

                  - `type: "tool_definition"`

                    default: tool_definition

                  - `definition: BetaResponseToolUnion`

                    - `BetaResponseTool object`

                      A custom tool definition, as sent.

                      - `type: optional "custom" or null`

                      - `input_schema: BetaResponseToolInputSchema`

                        [JSON schema](https://json-schema.org/draft/2020-12) for this tool's input.

                        This defines the shape of the `input` that your tool accepts and that the model will produce.

                        - `type: "object"`

                        - `properties: optional map[unknown] or null`

                        - `required: optional array of string or null`

                      - `name: string`

                        Name of the tool.

                        This is how the tool will be called by the model and in `tool_use` blocks.

                        minLength: 1, maxLength: 128, pattern: ^[a-zA-Z0-9_-]{1,128}$

                      - `allowed_callers: optional array of "direct" or "code_execution_20250825" or "code_execution_20260120" or "code_execution_20260521"`

                        - `"direct"`

                        - `"code_execution_20250825"`

                        - `"code_execution_20260120"`

                        - `"code_execution_20260521"`

                      - `defer_loading: optional boolean`

                        If true, tool will not be included in initial system prompt. Only loaded when returned via tool_reference from tool search.

                      - `description: optional string`

                        Description of what this tool does.

                        Tool descriptions should be as detailed as possible. The more information that the model has about what the tool is and how to use it, the better it will perform. You can use natural language descriptions to reinforce important aspects of the tool input JSON schema.

                      - `eager_input_streaming: optional boolean or null`

                        Enable eager input streaming for this tool. When true, tool input parameters will be streamed incrementally as they are generated, and types will be inferred on-the-fly rather than buffering the full JSON output. When false, streaming is disabled for this tool even if the fine-grained-tool-streaming beta is active. When null (default), uses the default behavior based on beta headers.

                      - `input_examples: optional array of map[unknown]`

                      - `strict: optional boolean`

                        When true, guarantees schema validation on tool names and inputs

                    - `BetaToolBash20241022 object`

                      - `type: "bash_20241022"`

                      - `name: "bash"`

                        Name of the tool.

                        This is how the tool will be called by the model and in `tool_use` blocks.

                      - `allowed_callers: optional array of "direct" or "code_execution_20250825" or "code_execution_20260120" or "code_execution_20260521"`

                        - `"direct"`

                        - `"code_execution_20250825"`

                        - `"code_execution_20260120"`

                        - `"code_execution_20260521"`

                      - `cache_control: optional BetaCacheControlEphemeral or null`

                        Create a cache control breakpoint at this content block.

                        - `type: "ephemeral"`

                        - `ttl: optional "5m" or "1h"`

                          The time-to-live for the cache control breakpoint.

                          This may be one the following values:

                          - `5m`: 5 minutes
                          - `1h`: 1 hour

                          Defaults to `5m`. See [prompt caching pricing](https://platform.claude.com/docs/en/build-with-claude/prompt-caching?sdk=http) for details.

                          - `"5m"`

                          - `"1h"`

                      - `defer_loading: optional boolean`

                        If true, tool will not be included in initial system prompt. Only loaded when returned via tool_reference from tool search.

                      - `input_examples: optional array of map[unknown]`

                      - `strict: optional boolean`

                        When true, guarantees schema validation on tool names and inputs

                    - `BetaToolBash20250124 object`

                      - `type: "bash_20250124"`

                      - `name: "bash"`

                        Name of the tool.

                        This is how the tool will be called by the model and in `tool_use` blocks.

                      - `allowed_callers: optional array of "direct" or "code_execution_20250825" or "code_execution_20260120" or "code_execution_20260521"`

                        - `"direct"`

                        - `"code_execution_20250825"`

                        - `"code_execution_20260120"`

                        - `"code_execution_20260521"`

                      - `cache_control: optional BetaCacheControlEphemeral or null`

                        Create a cache control breakpoint at this content block.

                      - `defer_loading: optional boolean`

                        If true, tool will not be included in initial system prompt. Only loaded when returned via tool_reference from tool search.

                      - `input_examples: optional array of map[unknown]`

                      - `strict: optional boolean`

                        When true, guarantees schema validation on tool names and inputs

                    - `BetaCodeExecutionTool20250522 object`

                      - `type: "code_execution_20250522"`

                      - `name: "code_execution"`

                        Name of the tool.

                        This is how the tool will be called by the model and in `tool_use` blocks.

                      - `allowed_callers: optional array of "direct" or "code_execution_20250825" or "code_execution_20260120" or "code_execution_20260521"`

                        - `"direct"`

                        - `"code_execution_20250825"`

                        - `"code_execution_20260120"`

                        - `"code_execution_20260521"`

                      - `cache_control: optional BetaCacheControlEphemeral or null`

                        Create a cache control breakpoint at this content block.

                      - `defer_loading: optional boolean`

                        If true, tool will not be included in initial system prompt. Only loaded when returned via tool_reference from tool search.

                      - `strict: optional boolean`

                        When true, guarantees schema validation on tool names and inputs

                    - `BetaCodeExecutionTool20250825 object`

                      - `type: "code_execution_20250825"`

                      - `name: "code_execution"`

                        Name of the tool.

                        This is how the tool will be called by the model and in `tool_use` blocks.

                      - `allowed_callers: optional array of "direct" or "code_execution_20250825" or "code_execution_20260120" or "code_execution_20260521"`

                        - `"direct"`

                        - `"code_execution_20250825"`

                        - `"code_execution_20260120"`

                        - `"code_execution_20260521"`

                      - `cache_control: optional BetaCacheControlEphemeral or null`

                        Create a cache control breakpoint at this content block.

                      - `defer_loading: optional boolean`

                        If true, tool will not be included in initial system prompt. Only loaded when returned via tool_reference from tool search.

                      - `strict: optional boolean`

                        When true, guarantees schema validation on tool names and inputs

                    - `BetaCodeExecutionTool20260120 object`

                      A `tools` entry for the code execution tool, version `code_execution_20260120`. It adds REPL state persistence to version `code_execution_20250825`.

                      REPL state persistence applies with programmatic tool calling. With it, the Python interpreter state, such as variable bindings, persists across requests that reuse the container.

                      See the [code execution tool guide](https://platform.claude.com/docs/en/agents-and-tools/tool-use/code-execution-tool?sdk=http#tool-versions) to learn what each tool version adds.

                      - `type: "code_execution_20260120"`

                      - `name: "code_execution"`

                        Name of the tool.

                        This is how the tool will be called by the model and in `tool_use` blocks.

                      - `allowed_callers: optional array of "direct" or "code_execution_20250825" or "code_execution_20260120" or "code_execution_20260521"`

                        - `"direct"`

                        - `"code_execution_20250825"`

                        - `"code_execution_20260120"`

                        - `"code_execution_20260521"`

                      - `cache_control: optional BetaCacheControlEphemeral or null`

                        Create a cache control breakpoint at this content block.

                      - `defer_loading: optional boolean`

                        If true, tool will not be included in initial system prompt. Only loaded when returned via tool_reference from tool search.

                      - `strict: optional boolean`

                        When true, guarantees schema validation on tool names and inputs

                    - `BetaCodeExecutionTool20260521 object`

                      Code execution tool with REPL state persistence.

                      - `type: "code_execution_20260521"`

                      - `name: "code_execution"`

                        Name of the tool.

                        This is how the tool will be called by the model and in `tool_use` blocks.

                      - `allowed_callers: optional array of "direct" or "code_execution_20250825" or "code_execution_20260120" or "code_execution_20260521"`

                        - `"direct"`

                        - `"code_execution_20250825"`

                        - `"code_execution_20260120"`

                        - `"code_execution_20260521"`

                      - `cache_control: optional BetaCacheControlEphemeral or null`

                        Create a cache control breakpoint at this content block.

                      - `defer_loading: optional boolean`

                        If true, tool will not be included in initial system prompt. Only loaded when returned via tool_reference from tool search.

                      - `strict: optional boolean`

                        When true, guarantees schema validation on tool names and inputs

                    - `BetaBrowserToolset20260801 object`

                      The browser toolset: a single `tools[]` entry (carrying no
                      `name`) that declares the browser tool family. The model is served
                      the family's tool with any members disabled via `configs` removed
                      from its schema.

                      - `type: "browser_toolset_20260801"`

                      - `cache_control: optional BetaCacheControlEphemeral or null`

                        Create a cache control breakpoint at this content block.

                      - `configs: optional BetaBrowserToolsetConfigs or null`

                        Sparse per-member overrides, keyed by member name. Absent, null, and {} are equivalent; a member's defaults apply wherever its key is absent.

                        - `type: optional BetaBrowserTypeConfig or null`

                          `type`'s config overrides.

                          - `defer_loading: optional boolean or null`

                            Defer loading for this member. Must resolve to the same value on every enabled member of the toolset.

                          - `enabled: optional boolean or null`

                            Whether this member is offered to the model. Default is per member, per the toolset's documentation. A member whose enabled resolves false is withheld from the served schema.

                        - `close_tab: optional BetaBrowserCloseTabConfig or null`

                          `close_tab`'s config overrides.

                          - `defer_loading: optional boolean or null`

                            Defer loading for this member. Must resolve to the same value on every enabled member of the toolset.

                          - `enabled: optional boolean or null`

                            Whether this member is offered to the model. Default is per member, per the toolset's documentation. A member whose enabled resolves false is withheld from the served schema.

                        - `double_click: optional BetaBrowserDoubleClickConfig or null`

                          `double_click`'s config overrides.

                          - `defer_loading: optional boolean or null`

                            Defer loading for this member. Must resolve to the same value on every enabled member of the toolset.

                          - `enabled: optional boolean or null`

                            Whether this member is offered to the model. Default is per member, per the toolset's documentation. A member whose enabled resolves false is withheld from the served schema.

                        - `file_upload: optional BetaBrowserFileUploadConfig or null`

                          `file_upload`'s config overrides.

                          - `defer_loading: optional boolean or null`

                            Defer loading for this member. Must resolve to the same value on every enabled member of the toolset.

                          - `enabled: optional boolean or null`

                            Whether this member is offered to the model. Default is per member, per the toolset's documentation. A member whose enabled resolves false is withheld from the served schema.

                        - `find: optional BetaBrowserFindConfig or null`

                          `find`'s config overrides.

                          - `defer_loading: optional boolean or null`

                            Defer loading for this member. Must resolve to the same value on every enabled member of the toolset.

                          - `enabled: optional boolean or null`

                            Whether this member is offered to the model. Default is per member, per the toolset's documentation. A member whose enabled resolves false is withheld from the served schema.

                        - `form_input: optional BetaBrowserFormInputConfig or null`

                          `form_input`'s config overrides.

                          - `defer_loading: optional boolean or null`

                            Defer loading for this member. Must resolve to the same value on every enabled member of the toolset.

                          - `enabled: optional boolean or null`

                            Whether this member is offered to the model. Default is per member, per the toolset's documentation. A member whose enabled resolves false is withheld from the served schema.

                        - `get_page_text: optional BetaBrowserGetPageTextConfig or null`

                          `get_page_text`'s config overrides.

                          - `defer_loading: optional boolean or null`

                            Defer loading for this member. Must resolve to the same value on every enabled member of the toolset.

                          - `enabled: optional boolean or null`

                            Whether this member is offered to the model. Default is per member, per the toolset's documentation. A member whose enabled resolves false is withheld from the served schema.

                        - `hold_key: optional BetaBrowserHoldKeyConfig or null`

                          `hold_key`'s config overrides.

                          - `defer_loading: optional boolean or null`

                            Defer loading for this member. Must resolve to the same value on every enabled member of the toolset.

                          - `enabled: optional boolean or null`

                            Whether this member is offered to the model. Default is per member, per the toolset's documentation. A member whose enabled resolves false is withheld from the served schema.

                        - `hover: optional BetaBrowserHoverConfig or null`

                          `hover`'s config overrides.

                          - `defer_loading: optional boolean or null`

                            Defer loading for this member. Must resolve to the same value on every enabled member of the toolset.

                          - `enabled: optional boolean or null`

                            Whether this member is offered to the model. Default is per member, per the toolset's documentation. A member whose enabled resolves false is withheld from the served schema.

                        - `javascript_exec: optional BetaBrowserJavaScriptExecConfig or null`

                          `javascript_exec`'s config overrides.

                          - `defer_loading: optional boolean or null`

                            Defer loading for this member. Must resolve to the same value on every enabled member of the toolset.

                          - `enabled: optional boolean or null`

                            Whether this member is offered to the model. Default is per member, per the toolset's documentation. A member whose enabled resolves false is withheld from the served schema.

                        - `key: optional BetaBrowserKeyConfig or null`

                          `key`'s config overrides.

                          - `defer_loading: optional boolean or null`

                            Defer loading for this member. Must resolve to the same value on every enabled member of the toolset.

                          - `enabled: optional boolean or null`

                            Whether this member is offered to the model. Default is per member, per the toolset's documentation. A member whose enabled resolves false is withheld from the served schema.

                        - `left_click: optional BetaBrowserLeftClickConfig or null`

                          `left_click`'s config overrides.

                          - `defer_loading: optional boolean or null`

                            Defer loading for this member. Must resolve to the same value on every enabled member of the toolset.

                          - `enabled: optional boolean or null`

                            Whether this member is offered to the model. Default is per member, per the toolset's documentation. A member whose enabled resolves false is withheld from the served schema.

                        - `left_click_drag: optional BetaBrowserLeftClickDragConfig or null`

                          `left_click_drag`'s config overrides.

                          - `defer_loading: optional boolean or null`

                            Defer loading for this member. Must resolve to the same value on every enabled member of the toolset.

                          - `enabled: optional boolean or null`

                            Whether this member is offered to the model. Default is per member, per the toolset's documentation. A member whose enabled resolves false is withheld from the served schema.

                        - `left_mouse_down: optional BetaBrowserLeftMouseDownConfig or null`

                          `left_mouse_down`'s config overrides.

                          - `defer_loading: optional boolean or null`

                            Defer loading for this member. Must resolve to the same value on every enabled member of the toolset.

                          - `enabled: optional boolean or null`

                            Whether this member is offered to the model. Default is per member, per the toolset's documentation. A member whose enabled resolves false is withheld from the served schema.

                        - `left_mouse_up: optional BetaBrowserLeftMouseUpConfig or null`

                          `left_mouse_up`'s config overrides.

                          - `defer_loading: optional boolean or null`

                            Defer loading for this member. Must resolve to the same value on every enabled member of the toolset.

                          - `enabled: optional boolean or null`

                            Whether this member is offered to the model. Default is per member, per the toolset's documentation. A member whose enabled resolves false is withheld from the served schema.

                        - `list_tabs: optional BetaBrowserListTabsConfig or null`

                          `list_tabs`'s config overrides.

                          - `defer_loading: optional boolean or null`

                            Defer loading for this member. Must resolve to the same value on every enabled member of the toolset.

                          - `enabled: optional boolean or null`

                            Whether this member is offered to the model. Default is per member, per the toolset's documentation. A member whose enabled resolves false is withheld from the served schema.

                        - `middle_click: optional BetaBrowserMiddleClickConfig or null`

                          `middle_click`'s config overrides.

                          - `defer_loading: optional boolean or null`

                            Defer loading for this member. Must resolve to the same value on every enabled member of the toolset.

                          - `enabled: optional boolean or null`

                            Whether this member is offered to the model. Default is per member, per the toolset's documentation. A member whose enabled resolves false is withheld from the served schema.

                        - `mouse_move: optional BetaBrowserMouseMoveConfig or null`

                          `mouse_move`'s config overrides.

                          - `defer_loading: optional boolean or null`

                            Defer loading for this member. Must resolve to the same value on every enabled member of the toolset.

                          - `enabled: optional boolean or null`

                            Whether this member is offered to the model. Default is per member, per the toolset's documentation. A member whose enabled resolves false is withheld from the served schema.

                        - `navigate: optional BetaBrowserNavigateConfig or null`

                          `navigate`'s config overrides.

                          - `defer_loading: optional boolean or null`

                            Defer loading for this member. Must resolve to the same value on every enabled member of the toolset.

                          - `enabled: optional boolean or null`

                            Whether this member is offered to the model. Default is per member, per the toolset's documentation. A member whose enabled resolves false is withheld from the served schema.

                        - `new_tab: optional BetaBrowserNewTabConfig or null`

                          `new_tab`'s config overrides.

                          - `defer_loading: optional boolean or null`

                            Defer loading for this member. Must resolve to the same value on every enabled member of the toolset.

                          - `enabled: optional boolean or null`

                            Whether this member is offered to the model. Default is per member, per the toolset's documentation. A member whose enabled resolves false is withheld from the served schema.

                        - `read_console: optional BetaBrowserReadConsoleConfig or null`

                          `read_console`'s config overrides.

                          - `defer_loading: optional boolean or null`

                            Defer loading for this member. Must resolve to the same value on every enabled member of the toolset.

                          - `enabled: optional boolean or null`

                            Whether this member is offered to the model. Default is per member, per the toolset's documentation. A member whose enabled resolves false is withheld from the served schema.

                        - `read_network: optional BetaBrowserReadNetworkConfig or null`

                          `read_network`'s config overrides.

                          - `defer_loading: optional boolean or null`

                            Defer loading for this member. Must resolve to the same value on every enabled member of the toolset.

                          - `enabled: optional boolean or null`

                            Whether this member is offered to the model. Default is per member, per the toolset's documentation. A member whose enabled resolves false is withheld from the served schema.

                        - `read_page: optional BetaBrowserReadPageConfig or null`

                          `read_page`'s config overrides.

                          - `defer_loading: optional boolean or null`

                            Defer loading for this member. Must resolve to the same value on every enabled member of the toolset.

                          - `enabled: optional boolean or null`

                            Whether this member is offered to the model. Default is per member, per the toolset's documentation. A member whose enabled resolves false is withheld from the served schema.

                        - `right_click: optional BetaBrowserRightClickConfig or null`

                          `right_click`'s config overrides.

                          - `defer_loading: optional boolean or null`

                            Defer loading for this member. Must resolve to the same value on every enabled member of the toolset.

                          - `enabled: optional boolean or null`

                            Whether this member is offered to the model. Default is per member, per the toolset's documentation. A member whose enabled resolves false is withheld from the served schema.

                        - `screenshot: optional BetaBrowserScreenshotConfig or null`

                          `screenshot`'s config overrides.

                          - `defer_loading: optional boolean or null`

                            Defer loading for this member. Must resolve to the same value on every enabled member of the toolset.

                          - `enabled: optional boolean or null`

                            Whether this member is offered to the model. Default is per member, per the toolset's documentation. A member whose enabled resolves false is withheld from the served schema.

                        - `scroll: optional BetaBrowserScrollConfig or null`

                          `scroll`'s config overrides.

                          - `defer_loading: optional boolean or null`

                            Defer loading for this member. Must resolve to the same value on every enabled member of the toolset.

                          - `enabled: optional boolean or null`

                            Whether this member is offered to the model. Default is per member, per the toolset's documentation. A member whose enabled resolves false is withheld from the served schema.

                        - `scroll_to: optional BetaBrowserScrollToConfig or null`

                          `scroll_to`'s config overrides.

                          - `defer_loading: optional boolean or null`

                            Defer loading for this member. Must resolve to the same value on every enabled member of the toolset.

                          - `enabled: optional boolean or null`

                            Whether this member is offered to the model. Default is per member, per the toolset's documentation. A member whose enabled resolves false is withheld from the served schema.

                        - `switch_tab: optional BetaBrowserSwitchTabConfig or null`

                          `switch_tab`'s config overrides.

                          - `defer_loading: optional boolean or null`

                            Defer loading for this member. Must resolve to the same value on every enabled member of the toolset.

                          - `enabled: optional boolean or null`

                            Whether this member is offered to the model. Default is per member, per the toolset's documentation. A member whose enabled resolves false is withheld from the served schema.

                        - `triple_click: optional BetaBrowserTripleClickConfig or null`

                          `triple_click`'s config overrides.

                          - `defer_loading: optional boolean or null`

                            Defer loading for this member. Must resolve to the same value on every enabled member of the toolset.

                          - `enabled: optional boolean or null`

                            Whether this member is offered to the model. Default is per member, per the toolset's documentation. A member whose enabled resolves false is withheld from the served schema.

                        - `wait: optional BetaBrowserWaitConfig or null`

                          `wait`'s config overrides.

                          - `defer_loading: optional boolean or null`

                            Defer loading for this member. Must resolve to the same value on every enabled member of the toolset.

                          - `enabled: optional boolean or null`

                            Whether this member is offered to the model. Default is per member, per the toolset's documentation. A member whose enabled resolves false is withheld from the served schema.

                        - `zoom: optional BetaBrowserZoomConfig or null`

                          `zoom`'s config overrides.

                          - `defer_loading: optional boolean or null`

                            Defer loading for this member. Must resolve to the same value on every enabled member of the toolset.

                          - `enabled: optional boolean or null`

                            Whether this member is offered to the model. Default is per member, per the toolset's documentation. A member whose enabled resolves false is withheld from the served schema.

                    - `BetaToolComputerUse20241022 object`

                      - `type: "computer_20241022"`

                      - `display_height_px: number`

                        The height of the display in pixels.

                        minimum: 1

                      - `display_width_px: number`

                        The width of the display in pixels.

                        minimum: 1

                      - `name: "computer"`

                        Name of the tool.

                        This is how the tool will be called by the model and in `tool_use` blocks.

                      - `allowed_callers: optional array of "direct" or "code_execution_20250825" or "code_execution_20260120" or "code_execution_20260521"`

                        - `"direct"`

                        - `"code_execution_20250825"`

                        - `"code_execution_20260120"`

                        - `"code_execution_20260521"`

                      - `cache_control: optional BetaCacheControlEphemeral or null`

                        Create a cache control breakpoint at this content block.

                      - `defer_loading: optional boolean`

                        If true, tool will not be included in initial system prompt. Only loaded when returned via tool_reference from tool search.

                      - `display_number: optional number or null`

                        The X11 display number (e.g. 0, 1) for the display.

                        minimum: 0

                      - `input_examples: optional array of map[unknown]`

                      - `strict: optional boolean`

                        When true, guarantees schema validation on tool names and inputs

                    - `BetaMemoryTool20250818 object`

                      - `type: "memory_20250818"`

                      - `name: "memory"`

                        Name of the tool.

                        This is how the tool will be called by the model and in `tool_use` blocks.

                      - `allowed_callers: optional array of "direct" or "code_execution_20250825" or "code_execution_20260120" or "code_execution_20260521"`

                        - `"direct"`

                        - `"code_execution_20250825"`

                        - `"code_execution_20260120"`

                        - `"code_execution_20260521"`

                      - `cache_control: optional BetaCacheControlEphemeral or null`

                        Create a cache control breakpoint at this content block.

                      - `defer_loading: optional boolean`

                        If true, tool will not be included in initial system prompt. Only loaded when returned via tool_reference from tool search.

                      - `input_examples: optional array of map[unknown]`

                      - `strict: optional boolean`

                        When true, guarantees schema validation on tool names and inputs

                    - `BetaToolComputerUse20250124 object`

                      - `type: "computer_20250124"`

                      - `display_height_px: number`

                        The height of the display in pixels.

                        minimum: 1

                      - `display_width_px: number`

                        The width of the display in pixels.

                        minimum: 1

                      - `name: "computer"`

                        Name of the tool.

                        This is how the tool will be called by the model and in `tool_use` blocks.

                      - `allowed_callers: optional array of "direct" or "code_execution_20250825" or "code_execution_20260120" or "code_execution_20260521"`

                        - `"direct"`

                        - `"code_execution_20250825"`

                        - `"code_execution_20260120"`

                        - `"code_execution_20260521"`

                      - `cache_control: optional BetaCacheControlEphemeral or null`

                        Create a cache control breakpoint at this content block.

                      - `defer_loading: optional boolean`

                        If true, tool will not be included in initial system prompt. Only loaded when returned via tool_reference from tool search.

                      - `display_number: optional number or null`

                        The X11 display number (e.g. 0, 1) for the display.

                        minimum: 0

                      - `input_examples: optional array of map[unknown]`

                      - `strict: optional boolean`

                        When true, guarantees schema validation on tool names and inputs

                    - `BetaToolTextEditor20241022 object`

                      - `type: "text_editor_20241022"`

                      - `name: "str_replace_editor"`

                        Name of the tool.

                        This is how the tool will be called by the model and in `tool_use` blocks.

                      - `allowed_callers: optional array of "direct" or "code_execution_20250825" or "code_execution_20260120" or "code_execution_20260521"`

                        - `"direct"`

                        - `"code_execution_20250825"`

                        - `"code_execution_20260120"`

                        - `"code_execution_20260521"`

                      - `cache_control: optional BetaCacheControlEphemeral or null`

                        Create a cache control breakpoint at this content block.

                      - `defer_loading: optional boolean`

                        If true, tool will not be included in initial system prompt. Only loaded when returned via tool_reference from tool search.

                      - `input_examples: optional array of map[unknown]`

                      - `strict: optional boolean`

                        When true, guarantees schema validation on tool names and inputs

                    - `BetaToolComputerUse20251124 object`

                      - `type: "computer_20251124"`

                      - `display_height_px: number`

                        The height of the display in pixels.

                        minimum: 1

                      - `display_width_px: number`

                        The width of the display in pixels.

                        minimum: 1

                      - `name: "computer"`

                        Name of the tool.

                        This is how the tool will be called by the model and in `tool_use` blocks.

                      - `allowed_callers: optional array of "direct" or "code_execution_20250825" or "code_execution_20260120" or "code_execution_20260521"`

                        - `"direct"`

                        - `"code_execution_20250825"`

                        - `"code_execution_20260120"`

                        - `"code_execution_20260521"`

                      - `cache_control: optional BetaCacheControlEphemeral or null`

                        Create a cache control breakpoint at this content block.

                      - `defer_loading: optional boolean`

                        If true, tool will not be included in initial system prompt. Only loaded when returned via tool_reference from tool search.

                      - `display_number: optional number or null`

                        The X11 display number (e.g. 0, 1) for the display.

                        minimum: 0

                      - `enable_zoom: optional boolean`

                        Whether to enable an action to take a zoomed-in screenshot of the screen.

                      - `input_examples: optional array of map[unknown]`

                      - `strict: optional boolean`

                        When true, guarantees schema validation on tool names and inputs

                    - `BetaComputerToolset20260801 object`

                      The computer toolset: a single `tools[]` entry (carrying no
                      `name`) that declares the computer tool family. The model is
                      served the family's tool with any members disabled via `configs`
                      removed from its schema. Every member is enabled by default, zoom
                      included. The single-tool options `display_number` and
                      `enable_zoom` are not fields of a toolset entry — it carries only
                      `type`, `configs`, and `cache_control`; zoom is controlled
                      via `configs.zoom.enabled`.

                      - `type: "computer_toolset_20260801"`

                      - `cache_control: optional BetaCacheControlEphemeral or null`

                        Create a cache control breakpoint at this content block.

                      - `configs: optional BetaComputerToolsetConfigs or null`

                        Sparse per-member overrides, keyed by member name. Absent, null, and {} are equivalent; a member's defaults apply wherever its key is absent.

                        - `type: optional BetaComputerTypeConfig or null`

                          `type`'s config overrides.

                          - `defer_loading: optional boolean or null`

                            Defer loading for this member. Must resolve to the same value on every enabled member of the toolset.

                          - `enabled: optional boolean or null`

                            Whether this member is offered to the model. Default is per member, per the toolset's documentation. A member whose enabled resolves false is withheld from the served schema.

                        - `cursor_position: optional BetaComputerCursorPositionConfig or null`

                          `cursor_position`'s config overrides.

                          - `defer_loading: optional boolean or null`

                            Defer loading for this member. Must resolve to the same value on every enabled member of the toolset.

                          - `enabled: optional boolean or null`

                            Whether this member is offered to the model. Default is per member, per the toolset's documentation. A member whose enabled resolves false is withheld from the served schema.

                        - `double_click: optional BetaComputerDoubleClickConfig or null`

                          `double_click`'s config overrides.

                          - `defer_loading: optional boolean or null`

                            Defer loading for this member. Must resolve to the same value on every enabled member of the toolset.

                          - `enabled: optional boolean or null`

                            Whether this member is offered to the model. Default is per member, per the toolset's documentation. A member whose enabled resolves false is withheld from the served schema.

                        - `hold_key: optional BetaComputerHoldKeyConfig or null`

                          `hold_key`'s config overrides.

                          - `defer_loading: optional boolean or null`

                            Defer loading for this member. Must resolve to the same value on every enabled member of the toolset.

                          - `enabled: optional boolean or null`

                            Whether this member is offered to the model. Default is per member, per the toolset's documentation. A member whose enabled resolves false is withheld from the served schema.

                        - `key: optional BetaComputerKeyConfig or null`

                          `key`'s config overrides.

                          - `defer_loading: optional boolean or null`

                            Defer loading for this member. Must resolve to the same value on every enabled member of the toolset.

                          - `enabled: optional boolean or null`

                            Whether this member is offered to the model. Default is per member, per the toolset's documentation. A member whose enabled resolves false is withheld from the served schema.

                        - `left_click: optional BetaComputerLeftClickConfig or null`

                          `left_click`'s config overrides.

                          - `defer_loading: optional boolean or null`

                            Defer loading for this member. Must resolve to the same value on every enabled member of the toolset.

                          - `enabled: optional boolean or null`

                            Whether this member is offered to the model. Default is per member, per the toolset's documentation. A member whose enabled resolves false is withheld from the served schema.

                        - `left_click_drag: optional BetaComputerLeftClickDragConfig or null`

                          `left_click_drag`'s config overrides.

                          - `defer_loading: optional boolean or null`

                            Defer loading for this member. Must resolve to the same value on every enabled member of the toolset.

                          - `enabled: optional boolean or null`

                            Whether this member is offered to the model. Default is per member, per the toolset's documentation. A member whose enabled resolves false is withheld from the served schema.

                        - `left_mouse_down: optional BetaComputerLeftMouseDownConfig or null`

                          `left_mouse_down`'s config overrides.

                          - `defer_loading: optional boolean or null`

                            Defer loading for this member. Must resolve to the same value on every enabled member of the toolset.

                          - `enabled: optional boolean or null`

                            Whether this member is offered to the model. Default is per member, per the toolset's documentation. A member whose enabled resolves false is withheld from the served schema.

                        - `left_mouse_up: optional BetaComputerLeftMouseUpConfig or null`

                          `left_mouse_up`'s config overrides.

                          - `defer_loading: optional boolean or null`

                            Defer loading for this member. Must resolve to the same value on every enabled member of the toolset.

                          - `enabled: optional boolean or null`

                            Whether this member is offered to the model. Default is per member, per the toolset's documentation. A member whose enabled resolves false is withheld from the served schema.

                        - `middle_click: optional BetaComputerMiddleClickConfig or null`

                          `middle_click`'s config overrides.

                          - `defer_loading: optional boolean or null`

                            Defer loading for this member. Must resolve to the same value on every enabled member of the toolset.

                          - `enabled: optional boolean or null`

                            Whether this member is offered to the model. Default is per member, per the toolset's documentation. A member whose enabled resolves false is withheld from the served schema.

                        - `mouse_move: optional BetaComputerMouseMoveConfig or null`

                          `mouse_move`'s config overrides.

                          - `defer_loading: optional boolean or null`

                            Defer loading for this member. Must resolve to the same value on every enabled member of the toolset.

                          - `enabled: optional boolean or null`

                            Whether this member is offered to the model. Default is per member, per the toolset's documentation. A member whose enabled resolves false is withheld from the served schema.

                        - `right_click: optional BetaComputerRightClickConfig or null`

                          `right_click`'s config overrides.

                          - `defer_loading: optional boolean or null`

                            Defer loading for this member. Must resolve to the same value on every enabled member of the toolset.

                          - `enabled: optional boolean or null`

                            Whether this member is offered to the model. Default is per member, per the toolset's documentation. A member whose enabled resolves false is withheld from the served schema.

                        - `screenshot: optional BetaComputerScreenshotConfig or null`

                          `screenshot`'s config overrides.

                          - `defer_loading: optional boolean or null`

                            Defer loading for this member. Must resolve to the same value on every enabled member of the toolset.

                          - `enabled: optional boolean or null`

                            Whether this member is offered to the model. Default is per member, per the toolset's documentation. A member whose enabled resolves false is withheld from the served schema.

                        - `scroll: optional BetaComputerScrollConfig or null`

                          `scroll`'s config overrides.

                          - `defer_loading: optional boolean or null`

                            Defer loading for this member. Must resolve to the same value on every enabled member of the toolset.

                          - `enabled: optional boolean or null`

                            Whether this member is offered to the model. Default is per member, per the toolset's documentation. A member whose enabled resolves false is withheld from the served schema.

                        - `triple_click: optional BetaComputerTripleClickConfig or null`

                          `triple_click`'s config overrides.

                          - `defer_loading: optional boolean or null`

                            Defer loading for this member. Must resolve to the same value on every enabled member of the toolset.

                          - `enabled: optional boolean or null`

                            Whether this member is offered to the model. Default is per member, per the toolset's documentation. A member whose enabled resolves false is withheld from the served schema.

                        - `wait: optional BetaComputerWaitConfig or null`

                          `wait`'s config overrides.

                          - `defer_loading: optional boolean or null`

                            Defer loading for this member. Must resolve to the same value on every enabled member of the toolset.

                          - `enabled: optional boolean or null`

                            Whether this member is offered to the model. Default is per member, per the toolset's documentation. A member whose enabled resolves false is withheld from the served schema.

                        - `zoom: optional BetaComputerZoomConfig or null`

                          `zoom`'s config overrides.

                          - `defer_loading: optional boolean or null`

                            Defer loading for this member. Must resolve to the same value on every enabled member of the toolset.

                          - `enabled: optional boolean or null`

                            Whether this member is offered to the model. Default is per member, per the toolset's documentation. A member whose enabled resolves false is withheld from the served schema.

                    - `BetaToolTextEditor20250124 object`

                      - `type: "text_editor_20250124"`

                      - `name: "str_replace_editor"`

                        Name of the tool.

                        This is how the tool will be called by the model and in `tool_use` blocks.

                      - `allowed_callers: optional array of "direct" or "code_execution_20250825" or "code_execution_20260120" or "code_execution_20260521"`

                        - `"direct"`

                        - `"code_execution_20250825"`

                        - `"code_execution_20260120"`

                        - `"code_execution_20260521"`

                      - `cache_control: optional BetaCacheControlEphemeral or null`

                        Create a cache control breakpoint at this content block.

                      - `defer_loading: optional boolean`

                        If true, tool will not be included in initial system prompt. Only loaded when returned via tool_reference from tool search.

                      - `input_examples: optional array of map[unknown]`

                      - `strict: optional boolean`

                        When true, guarantees schema validation on tool names and inputs

                    - `BetaToolTextEditor20250429 object`

                      - `type: "text_editor_20250429"`

                      - `name: "str_replace_based_edit_tool"`

                        Name of the tool.

                        This is how the tool will be called by the model and in `tool_use` blocks.

                      - `allowed_callers: optional array of "direct" or "code_execution_20250825" or "code_execution_20260120" or "code_execution_20260521"`

                        - `"direct"`

                        - `"code_execution_20250825"`

                        - `"code_execution_20260120"`

                        - `"code_execution_20260521"`

                      - `cache_control: optional BetaCacheControlEphemeral or null`

                        Create a cache control breakpoint at this content block.

                      - `defer_loading: optional boolean`

                        If true, tool will not be included in initial system prompt. Only loaded when returned via tool_reference from tool search.

                      - `input_examples: optional array of map[unknown]`

                      - `strict: optional boolean`

                        When true, guarantees schema validation on tool names and inputs

                    - `BetaToolTextEditor20250728 object`

                      - `type: "text_editor_20250728"`

                      - `name: "str_replace_based_edit_tool"`

                        Name of the tool.

                        This is how the tool will be called by the model and in `tool_use` blocks.

                      - `allowed_callers: optional array of "direct" or "code_execution_20250825" or "code_execution_20260120" or "code_execution_20260521"`

                        - `"direct"`

                        - `"code_execution_20250825"`

                        - `"code_execution_20260120"`

                        - `"code_execution_20260521"`

                      - `cache_control: optional BetaCacheControlEphemeral or null`

                        Create a cache control breakpoint at this content block.

                      - `defer_loading: optional boolean`

                        If true, tool will not be included in initial system prompt. Only loaded when returned via tool_reference from tool search.

                      - `input_examples: optional array of map[unknown]`

                      - `max_characters: optional number or null`

                        Maximum number of characters to display when viewing a file. If not specified, defaults to displaying the full file.

                        minimum: 1

                      - `strict: optional boolean`

                        When true, guarantees schema validation on tool names and inputs

                    - `BetaWebSearchTool20250305 object`

                      - `type: "web_search_20250305"`

                      - `name: "web_search"`

                        Name of the tool.

                        This is how the tool will be called by the model and in `tool_use` blocks.

                      - `allowed_callers: optional array of "direct" or "code_execution_20250825" or "code_execution_20260120" or "code_execution_20260521"`

                        - `"direct"`

                        - `"code_execution_20250825"`

                        - `"code_execution_20260120"`

                        - `"code_execution_20260521"`

                      - `allowed_domains: optional array of string or null`

                        If provided, only these domains will be included in results. Cannot be used alongside `blocked_domains`.

                      - `blocked_domains: optional array of string or null`

                        If provided, these domains will never appear in results. Cannot be used alongside `allowed_domains`.

                      - `cache_control: optional BetaCacheControlEphemeral or null`

                        Create a cache control breakpoint at this content block.

                      - `defer_loading: optional boolean`

                        If true, tool will not be included in initial system prompt. Only loaded when returned via tool_reference from tool search.

                      - `max_uses: optional number or null`

                        Maximum number of times the tool can be used in the API request.

                        minimum: 1

                      - `strict: optional boolean`

                        When true, guarantees schema validation on tool names and inputs

                      - `user_location: optional BetaUserLocation or null`

                        Parameters for the user's location. Used to provide more relevant search results.

                        - `type: "approximate"`

                        - `city: optional string or null`

                          The city of the user.

                          minLength: 1, maxLength: 255

                        - `country: optional string or null`

                          The two letter [ISO country code](https://en.wikipedia.org/wiki/ISO_3166-1_alpha-2) of the user.

                          minLength: 2, maxLength: 2

                        - `region: optional string or null`

                          The region of the user.

                          minLength: 1, maxLength: 255

                        - `timezone: optional string or null`

                          The [IANA timezone](https://nodatime.org/TimeZones) of the user.

                          minLength: 1, maxLength: 255

                    - `BetaWebFetchTool20250910 object`

                      - `type: "web_fetch_20250910"`

                      - `name: "web_fetch"`

                        Name of the tool.

                        This is how the tool will be called by the model and in `tool_use` blocks.

                      - `allowed_callers: optional array of "direct" or "code_execution_20250825" or "code_execution_20260120" or "code_execution_20260521"`

                        - `"direct"`

                        - `"code_execution_20250825"`

                        - `"code_execution_20260120"`

                        - `"code_execution_20260521"`

                      - `allowed_domains: optional array of string or null`

                        List of domains to allow fetching from

                      - `blocked_domains: optional array of string or null`

                        List of domains to block fetching from

                      - `cache_control: optional BetaCacheControlEphemeral or null`

                        Create a cache control breakpoint at this content block.

                      - `citations: optional BetaCitationsConfigParam or null`

                        Citations configuration for fetched documents. Citations are disabled by default.

                        - `enabled: optional boolean`

                      - `defer_loading: optional boolean`

                        If true, tool will not be included in initial system prompt. Only loaded when returned via tool_reference from tool search.

                      - `max_content_tokens: optional number or null`

                        Maximum number of tokens used by including web page text content in the context. The limit is approximate and does not apply to binary content such as PDFs.

                        minimum: 1

                      - `max_uses: optional number or null`

                        Maximum number of times the tool can be used in the API request.

                        minimum: 1

                      - `strict: optional boolean`

                        When true, guarantees schema validation on tool names and inputs

                      - `url_sources: optional BetaWebFetchURLSources or null`

                        Which sources contribute to the set of URLs the tool may fetch. Omitted means every source.

                        - `client_tool_results: optional BetaWebFetchURLSourceAll or BetaWebFetchURLSourceNone or BetaWebFetchURLSourceOnly or BetaWebFetchURLSourceExcept`

                          Which client tools' results contribute fetchable URLs: "all", "none", or an only or except list of client tool names from tools[].

                          - `BetaWebFetchURLSourceAll object`

                            The `url_sources` variant under which a source contributes in
                            full: every result of the tool filter's source, or all user input.

                            - `type: "all"`

                          - `BetaWebFetchURLSourceNone object`

                            The `url_sources` variant under which a source contributes nothing:
                            no result of the tool filter's source, or no user input.

                            - `type: "none"`

                          - `BetaWebFetchURLSourceOnly object`

                            The tool filter variant under which only the named tools' results
                            contribute.

                            - `type: "only"`

                            - `tools: array of BetaWebFetchURLSourceToolReference`

                              - `type: "tool_reference"`

                              - `name: string`

                          - `BetaWebFetchURLSourceExcept object`

                            The tool filter variant under which every result but the named
                            tools' contributes.

                            - `type: "except"`

                            - `tools: array of BetaWebFetchURLSourceToolReference`

                              - `type: "tool_reference"`

                              - `name: string`

                        - `server_tool_results: optional BetaWebFetchURLSourceAll or BetaWebFetchURLSourceNone or BetaWebFetchURLSourceOnly or BetaWebFetchURLSourceExcept`

                          Which server tools' results contribute fetchable URLs: "all", "none", or an only or except list of server tool names from tools[]; only web_search and web_fetch results ever contribute.

                          - `BetaWebFetchURLSourceAll object`

                            The `url_sources` variant under which a source contributes in
                            full: every result of the tool filter's source, or all user input.

                          - `BetaWebFetchURLSourceNone object`

                            The `url_sources` variant under which a source contributes nothing:
                            no result of the tool filter's source, or no user input.

                          - `BetaWebFetchURLSourceOnly object`

                            The tool filter variant under which only the named tools' results
                            contribute.

                          - `BetaWebFetchURLSourceExcept object`

                            The tool filter variant under which every result but the named
                            tools' contributes.

                        - `user_input: optional BetaWebFetchURLSourceAll or BetaWebFetchURLSourceNone`

                          Whether URLs in user messages are fetchable: "all" or "none".

                          - `BetaWebFetchURLSourceAll object`

                            The `url_sources` variant under which a source contributes in
                            full: every result of the tool filter's source, or all user input.

                          - `BetaWebFetchURLSourceNone object`

                            The `url_sources` variant under which a source contributes nothing:
                            no result of the tool filter's source, or no user input.

                    - `BetaWebSearchTool20260209 object`

                      - `type: "web_search_20260209"`

                      - `name: "web_search"`

                        Name of the tool.

                        This is how the tool will be called by the model and in `tool_use` blocks.

                      - `allowed_callers: optional array of "direct" or "code_execution_20250825" or "code_execution_20260120" or "code_execution_20260521"`

                        - `"direct"`

                        - `"code_execution_20250825"`

                        - `"code_execution_20260120"`

                        - `"code_execution_20260521"`

                      - `allowed_domains: optional array of string or null`

                        If provided, only these domains will be included in results. Cannot be used alongside `blocked_domains`.

                      - `blocked_domains: optional array of string or null`

                        If provided, these domains will never appear in results. Cannot be used alongside `allowed_domains`.

                      - `cache_control: optional BetaCacheControlEphemeral or null`

                        Create a cache control breakpoint at this content block.

                      - `defer_loading: optional boolean`

                        If true, tool will not be included in initial system prompt. Only loaded when returned via tool_reference from tool search.

                      - `max_uses: optional number or null`

                        Maximum number of times the tool can be used in the API request.

                        minimum: 1

                      - `strict: optional boolean`

                        When true, guarantees schema validation on tool names and inputs

                      - `user_location: optional BetaUserLocation or null`

                        Parameters for the user's location. Used to provide more relevant search results.

                    - `BetaWebFetchTool20260209 object`

                      - `type: "web_fetch_20260209"`

                      - `name: "web_fetch"`

                        Name of the tool.

                        This is how the tool will be called by the model and in `tool_use` blocks.

                      - `allowed_callers: optional array of "direct" or "code_execution_20250825" or "code_execution_20260120" or "code_execution_20260521"`

                        - `"direct"`

                        - `"code_execution_20250825"`

                        - `"code_execution_20260120"`

                        - `"code_execution_20260521"`

                      - `allowed_domains: optional array of string or null`

                        List of domains to allow fetching from

                      - `blocked_domains: optional array of string or null`

                        List of domains to block fetching from

                      - `cache_control: optional BetaCacheControlEphemeral or null`

                        Create a cache control breakpoint at this content block.

                      - `citations: optional BetaCitationsConfigParam or null`

                        Citations configuration for fetched documents. Citations are disabled by default.

                      - `defer_loading: optional boolean`

                        If true, tool will not be included in initial system prompt. Only loaded when returned via tool_reference from tool search.

                      - `max_content_tokens: optional number or null`

                        Maximum number of tokens used by including web page text content in the context. The limit is approximate and does not apply to binary content such as PDFs.

                        minimum: 1

                      - `max_uses: optional number or null`

                        Maximum number of times the tool can be used in the API request.

                        minimum: 1

                      - `strict: optional boolean`

                        When true, guarantees schema validation on tool names and inputs

                      - `url_sources: optional BetaWebFetchURLSources or null`

                        Which sources contribute to the set of URLs the tool may fetch. Omitted means every source.

                    - `BetaWebFetchTool20260309 object`

                      Web fetch tool with use_cache parameter for bypassing cached content.

                      - `type: "web_fetch_20260309"`

                      - `name: "web_fetch"`

                        Name of the tool.

                        This is how the tool will be called by the model and in `tool_use` blocks.

                      - `allowed_callers: optional array of "direct" or "code_execution_20250825" or "code_execution_20260120" or "code_execution_20260521"`

                        - `"direct"`

                        - `"code_execution_20250825"`

                        - `"code_execution_20260120"`

                        - `"code_execution_20260521"`

                      - `allowed_domains: optional array of string or null`

                        List of domains to allow fetching from

                      - `blocked_domains: optional array of string or null`

                        List of domains to block fetching from

                      - `cache_control: optional BetaCacheControlEphemeral or null`

                        Create a cache control breakpoint at this content block.

                      - `citations: optional BetaCitationsConfigParam or null`

                        Citations configuration for fetched documents. Citations are disabled by default.

                      - `defer_loading: optional boolean`

                        If true, tool will not be included in initial system prompt. Only loaded when returned via tool_reference from tool search.

                      - `max_content_tokens: optional number or null`

                        Maximum number of tokens used by including web page text content in the context. The limit is approximate and does not apply to binary content such as PDFs.

                        minimum: 1

                      - `max_uses: optional number or null`

                        Maximum number of times the tool can be used in the API request.

                        minimum: 1

                      - `strict: optional boolean`

                        When true, guarantees schema validation on tool names and inputs

                      - `url_sources: optional BetaWebFetchURLSources or null`

                        Which sources contribute to the set of URLs the tool may fetch. Omitted means every source.

                      - `use_cache: optional boolean`

                        Whether to use cached content. Set to false to bypass the cache and fetch fresh content. Only set to false when the user explicitly requests fresh content or when fetching rapidly-changing sources.

                    - `BetaWebSearchTool20260318 object`

                      - `type: "web_search_20260318"`

                      - `name: "web_search"`

                        Name of the tool.

                        This is how the tool will be called by the model and in `tool_use` blocks.

                      - `allowed_callers: optional array of "direct" or "code_execution_20250825" or "code_execution_20260120" or "code_execution_20260521"`

                        - `"direct"`

                        - `"code_execution_20250825"`

                        - `"code_execution_20260120"`

                        - `"code_execution_20260521"`

                      - `allowed_domains: optional array of string or null`

                        If provided, only these domains will be included in results. Cannot be used alongside `blocked_domains`.

                      - `blocked_domains: optional array of string or null`

                        If provided, these domains will never appear in results. Cannot be used alongside `allowed_domains`.

                      - `cache_control: optional BetaCacheControlEphemeral or null`

                        Create a cache control breakpoint at this content block.

                      - `defer_loading: optional boolean`

                        If true, tool will not be included in initial system prompt. Only loaded when returned via tool_reference from tool search.

                      - `max_uses: optional number or null`

                        Maximum number of times the tool can be used in the API request.

                        minimum: 1

                      - `response_inclusion: optional "full" or "excluded"`

                        How this tool's result blocks appear in the API response when the result was consumed by a completed code_execution call in the same turn. 'full' returns the complete content (default). 'excluded' drops the nested server_tool_use and result block pair entirely. Results from direct calls, or from code_execution calls that paused before completing, are always returned in full so they can be sent back on the next turn.

                        - `"full"`

                        - `"excluded"`

                      - `strict: optional boolean`

                        When true, guarantees schema validation on tool names and inputs

                      - `user_location: optional BetaUserLocation or null`

                        Parameters for the user's location. Used to provide more relevant search results.

                    - `BetaWebFetchTool20260318 object`

                      - `type: "web_fetch_20260318"`

                      - `name: "web_fetch"`

                        Name of the tool.

                        This is how the tool will be called by the model and in `tool_use` blocks.

                      - `allowed_callers: optional array of "direct" or "code_execution_20250825" or "code_execution_20260120" or "code_execution_20260521"`

                        - `"direct"`

                        - `"code_execution_20250825"`

                        - `"code_execution_20260120"`

                        - `"code_execution_20260521"`

                      - `allowed_domains: optional array of string or null`

                        List of domains to allow fetching from

                      - `blocked_domains: optional array of string or null`

                        List of domains to block fetching from

                      - `cache_control: optional BetaCacheControlEphemeral or null`

                        Create a cache control breakpoint at this content block.

                      - `citations: optional BetaCitationsConfigParam or null`

                        Citations configuration for fetched documents. Citations are disabled by default.

                      - `defer_loading: optional boolean`

                        If true, tool will not be included in initial system prompt. Only loaded when returned via tool_reference from tool search.

                      - `max_content_tokens: optional number or null`

                        Maximum number of tokens used by including web page text content in the context. The limit is approximate and does not apply to binary content such as PDFs.

                        minimum: 1

                      - `max_uses: optional number or null`

                        Maximum number of times the tool can be used in the API request.

                        minimum: 1

                      - `response_inclusion: optional "full" or "excluded"`

                        How this tool's result blocks appear in the API response when the result was consumed by a completed code_execution call in the same turn. 'full' returns the complete content (default). 'excluded' drops the nested server_tool_use and result block pair entirely. Results from direct calls, or from code_execution calls that paused before completing, are always returned in full so they can be sent back on the next turn.

                        - `"full"`

                        - `"excluded"`

                      - `strict: optional boolean`

                        When true, guarantees schema validation on tool names and inputs

                      - `url_sources: optional BetaWebFetchURLSources or null`

                        Which sources contribute to the set of URLs the tool may fetch. Omitted means every source.

                      - `use_cache: optional boolean`

                        Whether to use cached content. Set to false to bypass the cache and fetch fresh content. Only set to false when the user explicitly requests fresh content or when fetching rapidly-changing sources.

                    - `BetaAdvisorTool20260301 object`

                      - `type: "advisor_20260301"`

                      - `model: Model`

                        The model that will complete your prompt.

                        See [models](https://docs.anthropic.com/en/docs/models-overview) for additional details and options.

                        - `"claude-opus-5-6"`

                          Powerful intelligence for coding, knowledge work, and long-running agents

                        - `"claude-sonnet-5-6"`

                          Efficient model for coding and agents

                        - `"claude-fable-5-2"`

                          Built for the most ambitious work in coding, enterprise workflows, and the sciences

                        - `"claude-mythos-5-2"`

                          Built for the most demanding cybersecurity and life sciences research, available through verification programs

                        - `"claude-haiku-5-5"`

                          Fastest model for high-volume, real-time tasks

                        - `"claude-sonnet-5-5"`

                          Efficient model for coding and agents

                        - `"claude-fable-5-1"`

                          Frontier intelligence for ambitious tasks across coding, scientific discovery, and enterprise workflows

                        - `"claude-opus-5-5"`

                          Powerful intelligence for coding, knowledge work, and long-running agents

                        - `"claude-mythos-5-1"`

                          Our most capable model for cybersecurity and biology research, available through trusted access programs

                        - `"claude-sonnet-5"`

                          Efficient model for coding and agents

                        - `"claude-fable-5"`

                          Next generation of intelligence for the hardest knowledge work and coding problems

                        - `"claude-mythos-5"`

                          Most capable model for cybersecurity and biology research

                        - `"claude-opus-5"`

                          Powerful intelligence for long-running agents and coding

                        - `"claude-opus-4-8"`

                          Powerful intelligence for long-running agents and coding

                        - `"claude-opus-4-7"`

                          Powerful intelligence for long-running agents and coding

                        - `"claude-opus-4-6"`

                          Powerful intelligence for long-running agents and coding

                        - `"claude-sonnet-4-6"`

                          Best combination of speed and intelligence

                        - `"claude-haiku-4-5"`

                        - `"claude-haiku-4-5-20251001"`

                        - `"claude-opus-4-5"`

                          **Deprecated**: Will reach end-of-life on January 22, 2027. Please migrate to claude-opus-5-5. Visit https://docs.anthropic.com/en/docs/resources/model-deprecations for more information.

                          Powerful intelligence for long-running agents and coding

                        - `"claude-opus-4-5-20251101"`

                          **Deprecated**: Will reach end-of-life on January 22, 2027. Please migrate to claude-opus-5-5. Visit https://docs.anthropic.com/en/docs/resources/model-deprecations for more information.

                          Powerful intelligence for long-running agents and coding

                        - `string`

                      - `name: "advisor"`

                        Name of the tool.

                        This is how the tool will be called by the model and in `tool_use` blocks.

                      - `allowed_callers: optional array of "direct" or "code_execution_20250825" or "code_execution_20260120" or "code_execution_20260521"`

                        - `"direct"`

                        - `"code_execution_20250825"`

                        - `"code_execution_20260120"`

                        - `"code_execution_20260521"`

                      - `cache_control: optional BetaCacheControlEphemeral or null`

                        Create a cache control breakpoint at this content block.

                      - `caching: optional BetaCacheControlEphemeral or null`

                        Caching for the advisor's own prompt. When set, each advisor call writes a cache entry at the given TTL so subsequent calls in the same conversation read the stable prefix. When omitted, the advisor prompt is not cached.

                      - `defer_loading: optional boolean`

                        If true, tool will not be included in initial system prompt. Only loaded when returned via tool_reference from tool search.

                      - `max_tokens: optional number or null`

                        Bounds the advisor's total output (thinking + text) per call. When the advisor hits this cap, the returned advisor_result or advisor_redacted_result block carries stop_reason='max_tokens', and a truncation note is appended to the advice text the worker model sees (inside the encrypted blob in redacted mode). When set, the API also passes the advisor its remaining-token budget, so the advisor shapes its output toward the cap. When omitted, the advisor model's default output cap applies and the API doesn't pass a budget.

                        minimum: 1024

                      - `max_uses: optional number or null`

                        Maximum number of times the tool can be used in the API request.

                        minimum: 1

                      - `strict: optional boolean`

                        When true, guarantees schema validation on tool names and inputs

                    - `BetaToolSearchToolBM25_20251119 object`

                      - `type: "tool_search_tool_bm25_20251119" or "tool_search_tool_bm25"`

                        - `"tool_search_tool_bm25_20251119"`

                        - `"tool_search_tool_bm25"`

                      - `name: "tool_search_tool_bm25"`

                        Name of the tool.

                        This is how the tool will be called by the model and in `tool_use` blocks.

                      - `allowed_callers: optional array of "direct" or "code_execution_20250825" or "code_execution_20260120" or "code_execution_20260521"`

                        - `"direct"`

                        - `"code_execution_20250825"`

                        - `"code_execution_20260120"`

                        - `"code_execution_20260521"`

                      - `cache_control: optional BetaCacheControlEphemeral or null`

                        Create a cache control breakpoint at this content block.

                      - `defer_loading: optional boolean`

                        If true, tool will not be included in initial system prompt. Only loaded when returned via tool_reference from tool search.

                      - `strict: optional boolean`

                        When true, guarantees schema validation on tool names and inputs

                    - `BetaToolSearchToolRegex20251119 object`

                      - `type: "tool_search_tool_regex_20251119" or "tool_search_tool_regex"`

                        - `"tool_search_tool_regex_20251119"`

                        - `"tool_search_tool_regex"`

                      - `name: "tool_search_tool_regex"`

                        Name of the tool.

                        This is how the tool will be called by the model and in `tool_use` blocks.

                      - `allowed_callers: optional array of "direct" or "code_execution_20250825" or "code_execution_20260120" or "code_execution_20260521"`

                        - `"direct"`

                        - `"code_execution_20250825"`

                        - `"code_execution_20260120"`

                        - `"code_execution_20260521"`

                      - `cache_control: optional BetaCacheControlEphemeral or null`

                        Create a cache control breakpoint at this content block.

                      - `defer_loading: optional boolean`

                        If true, tool will not be included in initial system prompt. Only loaded when returned via tool_reference from tool search.

                      - `strict: optional boolean`

                        When true, guarantees schema validation on tool names and inputs

                    - `BetaMCPToolset object`

                      Configuration for a group of tools from an MCP server.

                      Allows configuring enabled status and defer_loading for all tools
                      from an MCP server, with optional per-tool overrides.

                      - `type: "mcp_toolset"`

                      - `mcp_server_name: string`

                        Name of the MCP server to configure tools for

                        minLength: 1, maxLength: 255

                      - `cache_control: optional BetaCacheControlEphemeral or null`

                        Create a cache control breakpoint at this content block.

                      - `configs: optional map[BetaMCPToolConfig] or null`

                        Configuration overrides for specific tools, keyed by tool name

                        - `defer_loading: optional boolean`

                        - `enabled: optional boolean`

                      - `default_config: optional BetaMCPToolDefaultConfig`

                        Default configuration applied to all tools from this server

                        - `defer_loading: optional boolean`

                        - `enabled: optional boolean`

                      - `tools: optional array of BetaMCPToolParam or null`

                        The server's tool listing, pinned: when present, the server is not asked for its tools before sampling and exactly these entries, with `default_config` and `configs` applied, are the toolset's tools. Copy it from the `mcp_tool_listing` block of an earlier response.

                        - `input_schema: map[unknown]`

                          The tool's input schema as the MCP server lists it, verbatim.

                        - `name: string`

                          The tool's name as the MCP server lists it (not prefixed with the server name).

                          minLength: 1

                        - `description: optional string or null`

                          The tool's description as the MCP server lists it.

                    - `BetaWaitTool20261101 object`

                      The tool that the model calls when it has nothing to do until a running
                      tool call has a result.

                      Declare it from the first request of a conversation, so that `tools` does not
                      change midway. A request must declare it once `messages` holds a `tool_result`
                      whose `status` is `running`, or a later result for the same call.

                      The API does not wait. After a `wait` call, send your next request when a
                      result is ready, or when any `timeout_seconds` in the `wait` call's input or
                      your `max_wait_seconds` has passed. In that request, answer the `wait` call
                      with a `tool_result` of its own, and send each ready result as a `tool_result`
                      with the `tool_use_id` of the call that it belongs to.

                      - `type: "wait_20261101"`

                      - `name: "wait"`

                        Name of the tool.

                        This is how the tool will be called by the model and in `tool_use` blocks.

                      - `cache_control: optional BetaCacheControlEphemeral or null`

                        Create a cache control breakpoint at this content block.

                      - `max_wait_seconds: optional number`

                        The longest that one wait may last, in seconds. The model is told this limit. The API does not enforce it, so your code must end the wait.

                        minimum: 1, maximum: 86400

            - `BetaResponseToolRemovalBlock object`

              An entry of a `compaction` block's `tool_changes`: a tool of the
              request's `tools` (or an MCP tool or toolset) that the compacted range
              withdrew. Send it back unchanged.

              - `type: "tool_removal"`

                default: tool_removal

              - `tool: BetaResponseToolChangeToolReference or BetaResponseToolChangeMCPToolReference or BetaResponseToolChangeMCPToolsetReference`

                A reference to the withdrawn `tools` entry, MCP tool or MCP toolset.

                - `BetaResponseToolChangeToolReference object`

                  Reference to a single tool, by the name the model uses to call it, as
                  a `compaction` block's `tool_changes` entry reports it: a tool
                  declared in `tools` or defined by an earlier `tool_addition` block.
                  Send it back unchanged with the block.

                - `BetaResponseToolChangeMCPToolReference object`

                  Reference to a single MCP tool, by its server and its name on that
                  server, as a `compaction` block's `tool_changes` entry reports it.
                  Send it back unchanged with the block.

                - `BetaResponseToolChangeMCPToolsetReference object`

                  Reference to every tool in the named MCP server's toolset, as a
                  `compaction` block's `tool_changes` entry reports it. Send it back
                  unchanged with the block.

        - `BetaFallbackBlock object`

          Marks the point in `content` where one model's output gives way to the next.

          One block appears per hop where a preceding model actually ran this turn and
          declined. A turn where no preceding model ran and declined has no such
          boundary and carries no block — the signal for whether a fallback model
          served the response is the presence of a `fallback_message` entry in
          `usage.iterations`, not this block.

          The block is treated like a server-tool content block for streaming: it
          arrives via the standard `content_block_start` / `content_block_stop`
          pair and carries no deltas.

          - `type: "fallback"`

            default: fallback

          - `from: BetaFallbackInfo`

            The model whose output ends at this point — the model that declined at this hop. When the declining hop is the requested model, its `model` echoes the top-level `model` string the caller sent (alias or canonical); when the declining hop is a fallback model, its `model` is that model's canonical id.

            - `model: Model`

              The model that will complete your prompt.

              See [models](https://docs.anthropic.com/en/docs/models-overview) for additional details and options.

          - `to: BetaFallbackInfo`

            The fallback model producing the content that follows this block. Its `model` is always the canonical id.

          - `trigger: BetaFallbackRefusalTrigger`

            What caused the `from` model to hand over at this hop.

            - `type: "refusal"`

              default: refusal

            - `category: "cyber" or "bio" or "frontier_llm" or 3 more or null`

              The policy category that triggered the `from` model's refusal at this hop. `null` when the refusal doesn't map to a named category. Same vocabulary as `stop_details.category`.

              - `"cyber"`

                The request could enable cyber harm, such as malware or exploit development. Benign cybersecurity work can also trigger this category.

              - `"bio"`

                The request could enable biological harm, such as dangerous lab methods. Beneficial life sciences work can also trigger this category.

              - `"frontier_llm"`

                The request may involve work that could speed up frontier AI development. Adjacent AI research work can also trigger this category.

              - `"reasoning_extraction"`

                The request asks the model to reproduce its internal reasoning in the response text. To get reasoning in a structured form instead, use [adaptive thinking](https://platform.claude.com/docs/en/build-with-claude/adaptive-thinking?sdk=http).

              - `"general_harms"`

                The request could be related to an area that was determined as harmful. Benign work might sometimes trigger this category.

              - `"cryptanalysis"`

                The request could help with research aimed at breaking widely used cryptography deployed in real-world systems, including legacy or deprecated schemes, or at solving the math problems that this cryptography relies on. Benign math and cybersecurity work can also trigger this category.

        - `BetaMCPToolListingBlock object`

          The tool listing the server fetched from an MCP server while producing
          this response. Send the assistant message back unchanged, this block
          included, so later requests use this listing instead of asking the MCP
          server again.

          - `type: "mcp_tool_listing"`

            default: mcp_tool_listing

          - `mcp_server_name: string`

          - `tools: array of BetaMCPTool`

            - `input_schema: map[unknown]`

            - `name: string`

            - `description: optional string`

      - `context_management: BetaContextManagementResponse or null`

        Context management response.

        Information about context management strategies applied during the request.

        - `applied_edits: array of BetaClearToolUses20250919EditResponse or BetaClearThinking20251015EditResponse`

          List of context management edits that were applied.

          - `BetaClearToolUses20250919EditResponse object`

            - `type: "clear_tool_uses_20250919"`

              The type of context management edit applied.

              default: clear_tool_uses_20250919

            - `cleared_input_tokens: number`

              Number of input tokens cleared by this edit.

              minimum: 0

            - `cleared_tool_uses: number`

              Number of tool uses that were cleared.

              minimum: 0

          - `BetaClearThinking20251015EditResponse object`

            - `type: "clear_thinking_20251015"`

              The type of context management edit applied.

              default: clear_thinking_20251015

            - `cleared_input_tokens: number`

              Number of input tokens cleared by this edit.

              minimum: 0

            - `cleared_thinking_turns: number`

              Number of thinking turns that were cleared.

              minimum: 0

      - `diagnostics: BetaDiagnostics or null`

        Request-level diagnostics. `null` when the request did not supply `diagnostics`, or when it did and no prompt-cache divergence was detected.

        - `cache_miss_reason: BetaCacheMissReason or null`

          Explains why the prompt cache could not fully reuse the prefix from the request identified by `diagnostics.previous_message_id`. `null` means diagnosis is still pending — the response was serialized before the background comparison completed.

          - `BetaCacheMissModelChanged object`

            A `cache_miss_reason` for a request whose `model` or `speed` differs from the previous request's.

            See the [cache diagnostics guide](https://platform.claude.com/docs/en/build-with-claude/cache-diagnostics?sdk=http#cache-miss-reason-types) to learn what to change for each reason.

            - `type: "model_changed"`

              default: model_changed

            - `cache_missed_input_tokens: number`

              Approximate number of input tokens that would have been read from cache had the prefix matched the previous request.

          - `BetaCacheMissSystemChanged object`

            A `cache_miss_reason` for a request whose `system` differs from the previous request's.

            See the [cache diagnostics guide](https://platform.claude.com/docs/en/build-with-claude/cache-diagnostics?sdk=http#cache-miss-reason-types) to learn what to change for each reason.

            - `type: "system_changed"`

              default: system_changed

            - `cache_missed_input_tokens: number`

              Approximate number of input tokens that would have been read from cache had the prefix matched the previous request.

          - `BetaCacheMissToolsChanged object`

            A `cache_miss_reason` for a request whose `tools` differ from the previous request's, for example because tools were added, removed, or reordered.

            See the [cache diagnostics guide](https://platform.claude.com/docs/en/build-with-claude/cache-diagnostics?sdk=http#cache-miss-reason-types) to learn what to change for each reason.

            - `type: "tools_changed"`

              default: tools_changed

            - `cache_missed_input_tokens: number`

              Approximate number of input tokens that would have been read from cache had the prefix matched the previous request.

          - `BetaCacheMissMessagesChanged object`

            A `cache_miss_reason` for a request whose `messages` differ from the previous request's in an earlier entry, instead of only having entries appended. The `model`, `system`, and `tools` match.

            See the [cache diagnostics guide](https://platform.claude.com/docs/en/build-with-claude/cache-diagnostics?sdk=http#cache-miss-reason-types) to learn what to change for each reason.

            - `type: "messages_changed"`

              default: messages_changed

            - `cache_missed_input_tokens: number`

              Approximate number of input tokens that would have been read from cache had the prefix matched the previous request.

          - `BetaCacheMissPreviousMessageNotFound object`

            A `cache_miss_reason` for when the API doesn't have a stored record of the request that `diagnostics.previous_message_id` references.

            This doesn't mean that this request changed.

            See the [cache diagnostics guide](https://platform.claude.com/docs/en/build-with-claude/cache-diagnostics?sdk=http#cache-miss-reason-types) to learn what to change for each reason.

            - `type: "previous_message_not_found"`

              default: previous_message_not_found

          - `BetaCacheMissUnavailable object`

            A `cache_miss_reason` for when the API can't give a diagnosis. The request itself was processed normally.

            This includes a request whose `model`, `system`, and `tools` match the previous request's but whose other prompt-affecting parameters, such as `thinking` or `tool_choice`, differ.

            See the [cache diagnostics guide](https://platform.claude.com/docs/en/build-with-claude/cache-diagnostics?sdk=http#cache-miss-reason-types) to learn what to change for each reason.

            - `type: "unavailable"`

              default: unavailable

      - `model: Model`

        The model that will complete your prompt.

        See [models](https://docs.anthropic.com/en/docs/models-overview) for additional details and options.

      - `role: "assistant"`

        Conversational role of the generated message.

        This will always be `"assistant"`.

        default: assistant

      - `stop_details: BetaStopDetails or null`

        Structured information about why model output stopped.

        This is `null` when the `stop_reason` has no additional detail to report.

        - `BetaRefusalStopDetails object`

          Structured information about a refusal.

          - `type: "refusal"`

            default: refusal

          - `category: "cyber" or "bio" or "frontier_llm" or 3 more or null`

            The policy category that triggered the refusal.

            `null` when the refusal doesn't map to a named category.

            - `"cyber"`

              The request could enable cyber harm, such as malware or exploit development. Benign cybersecurity work can also trigger this category.

            - `"bio"`

              The request could enable biological harm, such as dangerous lab methods. Beneficial life sciences work can also trigger this category.

            - `"frontier_llm"`

              The request may involve work that could speed up frontier AI development. Adjacent AI research work can also trigger this category.

            - `"reasoning_extraction"`

              The request asks the model to reproduce its internal reasoning in the response text. To get reasoning in a structured form instead, use [adaptive thinking](https://platform.claude.com/docs/en/build-with-claude/adaptive-thinking?sdk=http).

            - `"general_harms"`

              The request could be related to an area that was determined as harmful. Benign work might sometimes trigger this category.

            - `"cryptanalysis"`

              The request could help with research aimed at breaking widely used cryptography deployed in real-world systems, including legacy or deprecated schemes, or at solving the math problems that this cryptography relies on. Benign math and cybersecurity work can also trigger this category.

          - `explanation: string or null`

            Human-readable explanation of the refusal.

            This text is not guaranteed to be stable. `null` when no explanation is available for the category.

          - `fallback_credit_token: string or null`

            Opaque code that refunds the cache-miss cost when retrying this refused
            request on the fallback model. Pass it as `fallback_credit_token` on the
            retry request. Expires 5 minutes after the refusal.

            The retry is sent either with the same request body (`system`, `messages`,
            `tools`, and other render-shaping fields), or with the same body plus one
            appended `assistant` message whose content is the partial text (with any
            trailing whitespace stripped from the final text block) and paired
            server-tool blocks from this refusal — which also authorizes that
            appended turn as an assistant-prefill continuation on models that otherwise
            disallow prefill. A token minted mid-server-tool-loop whose partial content
            was continuable may only be redeemed the second way — if a same-body retry
            is rejected with a 400 saying the token must be redeemed by continuing the
            partial response, retry the second way instead. Either way: same workspace,
            same platform; a mismatch is a 400. Resending a token for an already-warm
            prefix is permitted but yields no additional credit.

            `null` when the refused model isn't eligible for a fallback credit.

          - `fallback_has_prefill_claim: boolean or null`

            Whether the accompanying `fallback_credit_token` may be redeemed with the
            appended-assistant retry form. Only set when `fallback_credit_token` is
            present.

            `true`: retry by resending the same request body plus one appended
            `assistant` message whose content is this response's `content` with any
            trailing whitespace stripped from the final text block and unpaired
            `tool_use` blocks omitted (the same appended-turn shape described on
            `fallback_credit_token`), with the token attached. `false`: retry by
            resending the original request body unchanged, with the token attached —
            the appended-assistant form is not available for this refusal (no
            continuable partial content, or the request uses `output_format` or a
            `tool_choice` that forces tool use). One exception: when the request used
            `output_format` or a forced `tool_choice` and the refusal arrived after
            server tools (including MCP connector tools) had already executed, the
            token may not be redeemable by either retry form; if the exact-body retry
            is then rejected with a 400 saying the token must be redeemed by
            continuing the partial response, discard the token and retry without it.

            Advisory: if an appended-assistant retry is rejected with a 400 despite
            `true`, fall back to resending the original request body with the token.

          - `recommended_model: string or null`

            The server's suggested retry target for this refusal. Populated when a fallback attempt could not be made (the fallback model's rate limit was exhausted, or it was overloaded); names the fallback model the caller can retry directly. Null otherwise.

          - `resumption: BetaRefusalStopDetailsResumption or null`

            Whether another model can take over the turn with a token. `null` when the request does not enable `resumption`. When it is set, `fallback_credit_token` and `fallback_has_prefill_claim` are `null`.

            - `BetaResumptionAvailableOnOtherModel object`

              This refusal has a token for another model.

              - `type: "available_on_other_model"`

                default: available_on_other_model

              - `token: string`

                Opaque token that lets another model take over the turn. Send the request again with `model` set to a permitted fallback target of the model that refused, without `fallbacks`, and with `resumption` set to `{"type": "enabled", "token": "..."}`, using this value as the token. To continue the turn, end `messages` in all of the complete blocks of the turn. To start again, send none of them. The token expires 5 minutes after the refusal.

            - `BetaResumptionUnavailable object`

              This stop has no token.

              - `type: "unavailable"`

                default: unavailable

        - `BetaPauseStopDetails object`

          The server paused the turn. The caller continues it by sending the request again with the response's content at the end of `messages` in an `assistant` message. That request also sends the token, or disables `resumption`.

          - `type: "pause_turn"`

            default: pause_turn

          - `resumption: BetaStopDetailsResumption`

            Whether this stop has a token.

            - `BetaResumptionAvailable object`

              This stop has a token.

              - `type: "available"`

                default: available

              - `token: string`

                Opaque token that continues the turn. Send the request again with the response's content at the end of `messages` in an `assistant` message, and `resumption` set to `{"type": "enabled", "token": "..."}`, using this value as the token.

                Store the token and send it back unchanged, within 24 hours. It can be far larger than the rest of the response, and its size and encoding can change.

            - `BetaResumptionUnavailable object`

              This stop has no token.

        - `BetaMaxTokensStopDetails object`

          The response reached `max_tokens`.

          - `type: "max_tokens"`

            default: max_tokens

          - `resumption: BetaStopDetailsResumption`

            Whether this stop has a token.

        - `BetaServerTimeoutStopDetails object`

          The response reached the server timeout.

          - `type: "server_timeout"`

            default: server_timeout

          - `resumption: BetaStopDetailsResumption`

            Whether this stop has a token.

        - `BetaEndTurnStopDetails object`

          The model reached a natural stopping point.

          - `type: "end_turn"`

            default: end_turn

        - `BetaToolUseStopDetails object`

          The model called one or more tools.

          - `type: "tool_use"`

            default: tool_use

        - `BetaStopSequenceStopDetails object`

          The model wrote a stop sequence.

          - `type: "stop_sequence"`

            default: stop_sequence

        - `BetaCompactionStopDetails object`

          The server compacted the conversation.

          - `type: "compaction"`

            default: compaction

        - `BetaModelContextWindowExceededStopDetails object`

          The turn filled the model's context window.

          - `type: "model_context_window_exceeded"`

            default: model_context_window_exceeded

        - `BetaSchemaEnforcementFailedStopDetails object`

          The model's output didn't match your schema.

          - `type: "schema_enforcement_failed"`

            default: schema_enforcement_failed

      - `stop_reason: BetaStopReason or null`

        The reason the response stopped.

        Possible values:

        * `"end_turn"`: The model reached a natural stopping point.
        * `"max_tokens"`: The response reached your `max_tokens` limit or the model's maximum.
        * `"stop_sequence"`: The model generated one of your `stop_sequences`.
        * `"tool_use"`: The model called one or more tools.
        * `"pause_turn"`: The API paused a long-running turn. To continue, send the response back as-is in another request.
        * `"refusal"`: Streaming classifiers intervened to handle a possible policy violation.
        * `"model_context_window_exceeded"`: The model reached its context window limit.
        * `"schema_enforcement_failed"`: The model's output didn't match the schema of your output format or strict tool. Discard the response, and don't run its tool calls.

        This value is null only in the `message_start` event of a streaming response.

        - `"end_turn"`

        - `"max_tokens"`

        - `"stop_sequence"`

        - `"tool_use"`

        - `"pause_turn"`

        - `"server_timeout"`

        - `"compaction"`

        - `"refusal"`

        - `"model_context_window_exceeded"`

        - `"schema_enforcement_failed"`

      - `stop_sequence: string or null`

        Which custom stop sequence was generated, if any.

        This value will be a non-null string if one of your custom stop sequences was generated.

      - `usage: BetaUsage`

        Billing and rate-limit usage.

        Anthropic's API bills and rate-limits by token counts, as tokens represent the underlying cost to our systems.

        Under the hood, the API transforms requests into a format suitable for the model. The model's output then goes through a parsing stage before becoming an API response. As a result, the token counts in `usage` will not match one-to-one with the exact visible content of an API request or response.

        For example, `output_tokens` will be non-zero, even for an empty string response from Claude.

        Total input tokens in a request is the summation of `input_tokens`, `cache_creation_input_tokens`, and `cache_read_input_tokens`.

        - `cache_creation: BetaCacheCreation or null`

          Breakdown of cached tokens by TTL

          - `ephemeral_1h_input_tokens: number`

            The number of input tokens used to create the 1 hour cache entry.

            default: 0, minimum: 0

          - `ephemeral_5m_input_tokens: number`

            The number of input tokens used to create the 5 minute cache entry.

            default: 0, minimum: 0

        - `cache_creation_input_tokens: number or null`

          The number of input tokens used to create the cache entry.

          minimum: 0

        - `cache_read_input_tokens: number or null`

          The number of input tokens read from the cache.

          minimum: 0

        - `fallback_credit: BetaFallbackCreditUsage or null`

          Outcome of the `fallback_credit_token` presented on this request.

          Present on every response to a non-batch request that carried a
          `fallback_credit_token`, in either redemption mode; absent otherwise (batch
          items accept and ignore the token and carry no outcome object).

          - `status: BetaFallbackCreditRedeemed or BetaFallbackCreditNotApplied`

            Whether the fallback-credit reprice was applied to this response's billing.

            A union discriminated on `type`. `redeemed`: the retry is billed as if
            the conversation had been on the retry model all along — including when the
            resulting shift is zero because there was nothing to move. `not_applied`:
            no reprice was applied; the arm's `reason` says why.

            - `BetaFallbackCreditRedeemed object`

              The reprice was applied: the retry is billed as if the conversation
              had been on the retry model all along.

              - `type: "redeemed"`

                default: redeemed

            - `BetaFallbackCreditNotApplied object`

              No reprice was applied; `reason` says why.

              - `type: "not_applied"`

                default: not_applied

              - `reason: "body_mismatch" or "continuation_excluded" or "continuation_only" or 9 more`

                Why the reprice was not applied.

                A closed enum; additions to the redemption-check vocabulary arrive as
                deliberate schema updates.

                - `"body_mismatch"`

                - `"continuation_excluded"`

                - `"continuation_only"`

                - `"expired"`

                - `"invalid_target_model"`

                - `"not_enabled"`

                - `"reprice_unavailable"`

                - `"temporarily_unavailable"`

                - `"variant_fields_present"`

                - `"wrong_organization"`

                - `"wrong_platform"`

                - `"wrong_workspace"`

              - `remove_to_redeem: optional array of string or null`

                Request fields to remove before retrying, so the retry can redeem this
                token.

                Present exactly when `reason` is `variant_fields_present` — never null,
                never an empty array; absent otherwise. Fields are named only from your own request, and only after
                the sealed variant hash matched. A served best-effort retry has already
                been billed at normal price; nothing redeems retroactively, but a corrected
                re-send inside the token's five-minute window can still redeem.

        - `inference_geo: string or null`

          The geographic region where inference was performed for this request.

        - `input_tokens: number`

          The number of input tokens which were used.

          minimum: 0

        - `iterations: BetaIterationsUsage or null`

          Per-iteration token usage breakdown.

          Each entry represents one sampling iteration, with its own input/output token counts and cache statistics, discriminated by `type`. For `message` entries (model sampling iterations, such as the turns of a server-side tool use loop), this allows you to:

          - Calculate the context window size from the last `message` entry
          - Understand token accumulation across server-side tool use loops

          A `compaction` entry reports the token usage of the compaction operation itself — the server-side request that summarizes the context being closed — NOT the size of the context that was compacted away, and its token counts can be much smaller than that closed context (for example, a compaction that closes a ~200k-token context can report only a few thousand tokens). Do not derive the context window size from a `compaction` entry, even when it is the last entry. A `compaction` entry's tokens are not included in the top-level `usage` fields. When an input-token trigger is in effect (the default — 150,000 tokens unless configured otherwise), each `compaction` entry closes a context that had reached at least that threshold, though the context can exceed it by the final iteration's output and tool results.

          - `BetaMessageIterationUsage object`

            Token usage for a sampling iteration.

            - `type: "message"`

              Usage for a sampling iteration

              default: message

            - `cache_creation: BetaCacheCreation or null`

              Breakdown of cached tokens by TTL

            - `cache_creation_input_tokens: number`

              The number of input tokens used to create the cache entry.

              default: 0, minimum: 0

            - `cache_read_input_tokens: number`

              The number of input tokens read from the cache.

              default: 0, minimum: 0

            - `input_tokens: number`

              The number of input tokens which were used.

              minimum: 0

            - `model: Model or null`

              The model that will complete your prompt.

              See [models](https://docs.anthropic.com/en/docs/models-overview) for additional details and options.

            - `output_tokens: number`

              The number of output tokens which were used.

              minimum: 0

          - `BetaCompactionIterationUsage object`

            Token usage for a compaction iteration.

            - `type: "compaction"`

              Usage for a compaction iteration

              default: compaction

            - `cache_creation: BetaCacheCreation or null`

              Breakdown of cached tokens by TTL

            - `cache_creation_input_tokens: number`

              The number of input tokens used to create the cache entry.

              default: 0, minimum: 0

            - `cache_read_input_tokens: number`

              The number of input tokens read from the cache.

              default: 0, minimum: 0

            - `input_tokens: number`

              The number of input tokens which were used.

              minimum: 0

            - `output_tokens: number`

              The number of output tokens which were used.

              minimum: 0

          - `BetaAdvisorMessageIterationUsage object`

            Token usage for an advisor sub-inference iteration.

            - `type: "advisor_message"`

              Usage for an advisor sub-inference iteration

              default: advisor_message

            - `cache_creation: BetaCacheCreation or null`

              Breakdown of cached tokens by TTL

            - `cache_creation_input_tokens: number`

              The number of input tokens used to create the cache entry.

              default: 0, minimum: 0

            - `cache_read_input_tokens: number`

              The number of input tokens read from the cache.

              default: 0, minimum: 0

            - `input_tokens: number`

              The number of input tokens which were used.

              minimum: 0

            - `model: Model`

              The model that will complete your prompt.

              See [models](https://docs.anthropic.com/en/docs/models-overview) for additional details and options.

            - `output_tokens: number`

              The number of output tokens which were used.

              minimum: 0

          - `BetaFallbackMessageIterationUsage object`

            Token usage for the fallback-model attempt of a server-side fallback request.

            The terminal entry of a fallback-served turn: when a fallback hop's
            output is the returned message, the entry for the iteration that
            completed it carries this type in place of `message`. A declined hop
            and the serving hop's earlier tool-loop iterations produce `message`
            entries. Whether a fallback model served the response is signalled by
            the presence of this entry in `usage.iterations`.

            - `type: "fallback_message"`

              Usage for the fallback-model attempt that served the response

              default: fallback_message

            - `cache_creation: BetaCacheCreation or null`

              Breakdown of cached tokens by TTL

            - `cache_creation_input_tokens: number`

              The number of input tokens used to create the cache entry.

              default: 0, minimum: 0

            - `cache_read_input_tokens: number`

              The number of input tokens read from the cache.

              default: 0, minimum: 0

            - `input_tokens: number`

              The number of input tokens which were used.

              minimum: 0

            - `model: Model`

              The model that will complete your prompt.

              See [models](https://docs.anthropic.com/en/docs/models-overview) for additional details and options.

            - `output_tokens: number`

              The number of output tokens which were used.

              minimum: 0

        - `output_tokens: number`

          The number of output tokens which were used.

          minimum: 0

        - `output_tokens_details: BetaOutputTokensDetails or null`

          Breakdown of output tokens by category.

          `output_tokens` remains the inclusive, authoritative total used for billing.
          This object provides a read-only decomposition for observability — for example,
          how many of the billed output tokens were spent on internal reasoning that may
          have been summarized before being returned to you.

          - `thinking_tokens: number`

            Number of output tokens the model generated as internal reasoning, including
            the thinking-block delimiter tokens.

            Reflects the raw reasoning the model produced, not the (possibly shorter)
            summarized thinking text returned in the response body. It may differ from the model's exact
            generation count by a small number of tokens. Always ≤ `output_tokens`;
            `output_tokens - thinking_tokens` approximates the non-reasoning output.

            default: 0, minimum: 0

        - `server_tool_use: BetaServerToolUsage or null`

          The number of server tool requests.

          - `web_fetch_requests: number`

            The number of web fetch tool requests.

            default: 0, minimum: 0

          - `web_search_requests: number`

            The number of web search tool requests.

            default: 0, minimum: 0

        - `service_tier: "standard" or "priority" or "batch" or null`

          If the request used the priority, standard, or batch tier.

          - `"standard"`

          - `"priority"`

          - `"batch"`

        - `speed: "standard" or "fast" or null`

          The inference speed mode used for this request.

          - `"standard"`

          - `"fast"`

      - `incomplete_content: optional array of BetaIncompleteContentBlock`

        The block that was left out of `content` because the response stopped before the block finished. `[]` when no block was left out or the block is not shown, and in `message_start`: a streaming client builds the list from the block that closes with `incomplete: true`. Do not send an item back in a request.

        - `BetaIncompleteTextBlock object`

          - `type: "incomplete_text"`

            default: incomplete_text

          - `citations: array of BetaTextCitation or null`

            - `BetaCitationCharLocation object`

            - `BetaCitationPageLocation object`

            - `BetaCitationContentBlockLocation object`

            - `BetaCitationsWebSearchResultLocation object`

            - `BetaCitationSearchResultLocation object`

          - `text: string`

        - `BetaIncompleteThinkingBlock object`

          - `type: "incomplete_thinking"`

            default: incomplete_thinking

          - `thinking: string`

        - `BetaIncompleteToolUseBlock object`

          - `type: "incomplete_tool_use"`

            default: incomplete_tool_use

          - `name: string`

          - `partial_json: string`

            The input so far. It can be empty, and it can be invalid JSON.

          - `tool_use_id: string`

          - `toolset_name: string or null`

          - `caller: optional BetaToolUseCaller`

            Which party invoked the tool call: the model directly, or a server tool on its behalf.

            - `BetaDirectCaller object`

              Tool invocation directly from the model.

            - `BetaServerToolCaller object`

              Tool invocation generated by a server-side tool.

            - `BetaServerToolCaller20260120 object`

        - `BetaIncompleteServerToolUseBlock object`

          - `type: "incomplete_server_tool_use"`

            default: incomplete_server_tool_use

          - `name: string`

          - `partial_json: string`

            The input so far. It can be empty, and it can be invalid JSON.

          - `tool_use_id: string`

          - `caller: optional BetaToolUseCaller`

            Which party invoked the tool call: the model directly, or a server tool on its behalf.

        - `BetaIncompleteMCPToolUseBlock object`

          - `type: "incomplete_mcp_tool_use"`

            default: incomplete_mcp_tool_use

          - `name: string`

          - `partial_json: string`

            The input so far. It can be empty, and it can be invalid JSON.

          - `server_name: string`

          - `tool_use_id: string`

      - `input_transformations: optional array of BetaInputTransformation or null`

        Changes the API made to the request's input before showing it to the model,
        and blocks that failed a binding check but were left unchanged: one entry per
        block, in request order. Two entry types today. `thinking_dropped` — a
        `thinking`, `redacted_thinking` or `connector_text` block from the request's
        `messages` that was removed from the prompt instead of being shown to the
        model because it failed a binding check. `thinking_mismatch_allowed` — a
        `thinking` or `redacted_thinking` block that failed the conversation check
        (the conversation before it differs from the one it was created in, or it
        carries no record of one on a model that requires it) and was shown to the
        model all the same, because that check is not enforced for this request.
        More entry types may be added over time; ignore types you do not recognize.

        Requires `anthropic-beta: thinking-binding-controls-2026-08-01`. With this
        header, models that support extended thinking always return this array, even
        if it's empty (`[]`). Without the header, the API can still remove blocks but
        won't report them. Removed blocks don't count toward `usage.input_tokens`;
        blocks left in place do. When streaming, the array arrives in `message_start`.
        If a `message_delta` event sends the array again, use the last copy. After a
        mid-stream server-side model fallback, that copy lists the entries for the
        model that served the response.

        - `BetaThinkingDroppedInputTransformation object`

          - `type: "thinking_dropped"`

            Always `thinking_dropped` for this entry type.

            default: thinking_dropped

          - `path: string`

            Where the removed block was in your request, as `messages.{i}.content.{j}`:
            `i` indexes the `messages` array you sent and `j` that message's `content`
            array — the same form error messages use.

          - `reason: "model_binding_mismatch" or "prefix_binding_mismatch" or "organization_binding_mismatch" or "end_user_binding_mismatch"`

            Which binding check removed the block: `model_binding_mismatch` — it was
            created by a model whose reasoning the requested model may not read;
            `prefix_binding_mismatch` — the conversation before it differs from the
            conversation it was created in (the rest of that turn's consecutive thinking
            blocks are removed with it, each with this reason);
            `organization_binding_mismatch` — it was created under a different
            organization (an Anthropic organization, AWS account or Google Cloud project)
            and this organization is not one of its additional organizations;
            `end_user_binding_mismatch` — it was created for a different end user, or
            was removed by the consumer-organization binding. A block that would fail
            several checks reports one reason, in this order of precedence:
            `organization_binding_mismatch`, `end_user_binding_mismatch`,
            `model_binding_mismatch`, `prefix_binding_mismatch`.

            - `"model_binding_mismatch"`

            - `"prefix_binding_mismatch"`

            - `"organization_binding_mismatch"`

            - `"end_user_binding_mismatch"`

        - `BetaThinkingMismatchAllowedInputTransformation object`

          - `type: "thinking_mismatch_allowed"`

            Always `thinking_mismatch_allowed` for this entry type.

            default: thinking_mismatch_allowed

          - `path: string`

            Where the block is in your request, as `messages.{i}.content.{j}`:
            `i` indexes the `messages` array you sent and `j` that message's `content`
            array — the same form error messages use.

          - `reason: "model_binding_mismatch" or "prefix_binding_mismatch" or "organization_binding_mismatch" or "end_user_binding_mismatch"`

            Which binding check the block failed; the block was shown to the model all
            the same. Always `prefix_binding_mismatch` today — the conversation before
            the block differs from the conversation it was created in, or the block
            carries no record of one on a model that requires it. Were the check
            enforced for this request, the block would have been removed or the request
            rejected (`thinking.block_binding.prefix_mismatch_behavior`). A removal also
            takes the rest of that turn's consecutive thinking blocks, whereas here each
            block is checked on its own, so `thinking_mismatch_allowed` entries are a
            lower bound on what enforcement would remove.

            - `"model_binding_mismatch"`

            - `"prefix_binding_mismatch"`

            - `"organization_binding_mismatch"`

            - `"end_user_binding_mismatch"`

  - `BetaMessageBatchErroredResult object`

    - `type: "errored"`

      default: errored

    - `error: BetaErrorResponse`

      - `type: "error"`

        default: error

      - `error: BetaErrorObject`

        - `BetaInvalidRequestErrorObject object`

          - `type: "invalid_request_error"`

            The broad category of the error.

            default: invalid_request_error

          - `message: string`

            A human-readable explanation of the error. Its wording can change, so don't match on it.

            default: Invalid request

        - `BetaAuthenticationErrorObject object`

          - `type: "authentication_error"`

            The broad category of the error.

            default: authentication_error

          - `message: string`

            A human-readable explanation of the error. Its wording can change, so don't match on it.

            default: Authentication error

        - `BetaBillingErrorObject object`

          - `type: "billing_error"`

            The broad category of the error.

            default: billing_error

          - `message: string`

            A human-readable explanation of the error. Its wording can change, so don't match on it.

            default: Billing error

        - `BetaPermissionErrorObject object`

          - `type: "permission_error"`

            The broad category of the error.

            default: permission_error

          - `message: string`

            A human-readable explanation of the error. Its wording can change, so don't match on it.

            default: Permission denied

        - `BetaNotFoundErrorObject object`

          - `type: "not_found_error"`

            The broad category of the error.

            default: not_found_error

          - `message: string`

            A human-readable explanation of the error. Its wording can change, so don't match on it.

            default: Not found

        - `BetaRateLimitErrorObject object`

          - `type: "rate_limit_error"`

            The broad category of the error.

            default: rate_limit_error

          - `message: string`

            A human-readable explanation of the error. Its wording can change, so don't match on it.

            default: Rate limited

        - `BetaGatewayTimeoutErrorObject object`

          - `type: "timeout_error"`

            The broad category of the error.

            default: timeout_error

          - `message: string`

            A human-readable explanation of the error. Its wording can change, so don't match on it.

            default: Request timeout

        - `BetaAPIErrorObject object`

          - `type: "api_error"`

            The broad category of the error.

            default: api_error

          - `message: string`

            A human-readable explanation of the error. Its wording can change, so don't match on it.

            default: Internal server error

        - `BetaOverloadedErrorObject object`

          - `type: "overloaded_error"`

            The broad category of the error.

            default: overloaded_error

          - `message: string`

            A human-readable explanation of the error. Its wording can change, so don't match on it.

            default: Overloaded

      - `request_id: string or null`

  - `BetaMessageBatchCanceledResult object`

    - `type: "canceled"`

      default: canceled

  - `BetaMessageBatchExpiredResult object`

    - `type: "expired"`

      default: expired

### Beta Message Batch Succeeded Result

- `BetaMessageBatchSucceededResult object`

  - `type: "succeeded"`

    default: succeeded

  - `message: BetaMessage`

    - `type: "message"`

      Object type.

      For Messages, this is always `"message"`.

      default: message

    - `id: string`

      Unique object identifier.

      The format and length of IDs may change over time.

    - `container: BetaContainer or null`

      Information about the container used in this request.

      This will be non-null if a container tool (e.g. code execution) was used.

      - `id: string`

        Identifier for the container used in this request

      - `expires_at: string`

        The time at which the container will expire.

        format: date-time

      - `skills: array of BetaContainerSkill or null`

        Skills loaded in the container

        - `type: "anthropic" or "custom"`

          Type of skill - either 'anthropic' (built-in) or 'custom' (user-defined)

          - `"anthropic"`

          - `"custom"`

        - `skill_id: string`

          Skill ID

          minLength: 1, maxLength: 64

        - `version: string`

          The resolved version: a skill version ID for custom skills.

          minLength: 1, maxLength: 64

    - `content: array of BetaContentBlock`

      Content generated by the model.

      This is an array of content blocks, each of which has a `type` that determines its shape.

      Example:

      ```json
      [{"type": "text", "text": "Hi, I'm Claude."}]
      ```

      If the request input `messages` ended with an `assistant` turn, then the response `content` will continue directly from that last turn. You can use this to constrain the model's output.

      For example, if the input `messages` were:

      ```json
      [
        {"role": "user", "content": "What's the Greek name for Sun? (A) Sol (B) Helios (C) Sun"},
        {"role": "assistant", "content": "The best answer is ("}
      ]
      ```

      Then the response `content` might be:

      ```json
      [{"type": "text", "text": "B)"}]
      ```

      - `BetaTextBlock object`

        - `type: "text"`

          default: text

        - `citations: array of BetaTextCitation or null`

          Citations supporting the text block.

          The type of citation returned will depend on the type of document being cited. Citing a PDF results in `page_location`, plain text results in `char_location`, and content document results in `content_block_location`.

          - `BetaCitationCharLocation object`

            - `type: "char_location"`

              default: char_location

            - `cited_text: string`

            - `document_index: number`

              minimum: 0

            - `document_title: string or null`

            - `end_char_index: number`

            - `file_id: string or null`

            - `start_char_index: number`

              minimum: 0

          - `BetaCitationPageLocation object`

            - `type: "page_location"`

              default: page_location

            - `cited_text: string`

            - `document_index: number`

              minimum: 0

            - `document_title: string or null`

            - `end_page_number: number`

            - `file_id: string or null`

            - `start_page_number: number`

              minimum: 1

          - `BetaCitationContentBlockLocation object`

            - `type: "content_block_location"`

              default: content_block_location

            - `cited_text: string`

              The full text of the cited block range, concatenated.

              Always equals the contents of `content[start_block_index:end_block_index]` joined together. The text block is the minimal citable unit; this field is never a substring of a single block. Not counted toward output tokens, and not counted toward input tokens when sent back in subsequent turns.

            - `document_index: number`

              minimum: 0

            - `document_title: string or null`

            - `end_block_index: number`

              Exclusive 0-based end index of the cited block range in the source's `content` array.

              Always greater than `start_block_index`; a single-block citation has `end_block_index = start_block_index + 1`.

            - `file_id: string or null`

            - `start_block_index: number`

              0-based index of the first cited block in the source's `content` array.

              minimum: 0

          - `BetaCitationsWebSearchResultLocation object`

            - `type: "web_search_result_location"`

              default: web_search_result_location

            - `cited_text: string`

            - `encrypted_index: string`

            - `title: string or null`

              maxLength: 512

            - `url: string`

          - `BetaCitationSearchResultLocation object`

            - `type: "search_result_location"`

              default: search_result_location

            - `cited_text: string`

              The full text of the cited block range, concatenated.

              Always equals the contents of `content[start_block_index:end_block_index]` joined together. The text block is the minimal citable unit; this field is never a substring of a single block. Not counted toward output tokens, and not counted toward input tokens when sent back in subsequent turns.

            - `end_block_index: number`

              Exclusive 0-based end index of the cited block range in the source's `content` array.

              Always greater than `start_block_index`; a single-block citation has `end_block_index = start_block_index + 1`.

            - `search_result_index: number`

              0-based index of the cited search result among all `search_result` content blocks in the request, in the order they appear across messages and tool results.

              Counted separately from `document_index`; server-side web search results are not included in this count.

              minimum: 0

            - `source: string`

            - `start_block_index: number`

              0-based index of the first cited block in the source's `content` array.

              minimum: 0

            - `title: string or null`

        - `text: string`

      - `BetaThinkingBlock object`

        - `type: "thinking"`

          default: thinking

        - `signature: string`

          A value used to verify that this thinking block was generated by Claude when it is passed back to the API.

          This is an opaque field and should not be interpreted or parsed. When passing thinking blocks back to the API (required when using tools with extended thinking), pass them back exactly as received, with this field intact.

          See [extended thinking](https://platform.claude.com/docs/en/build-with-claude/extended-thinking?sdk=http) for details.

        - `thinking: string`

          The text of Claude's thinking process for this block.

      - `BetaRedactedThinkingBlock object`

        - `type: "redacted_thinking"`

          default: redacted_thinking

        - `data: string`

          The contents of this redacted thinking block, returned when portions of the model's thinking were safety-redacted. This field is opaque and encrypted, with no readable content.

          Pass `redacted_thinking` blocks back to the API unchanged when continuing a multi-turn conversation.

          See [extended thinking](https://platform.claude.com/docs/en/build-with-claude/extended-thinking?sdk=http#redacted-thinking-blocks) for details.

      - `BetaToolUseBlock object`

        - `type: "tool_use"`

          default: tool_use

        - `id: string`

          pattern: ^[a-zA-Z0-9_-]+$

        - `input: map[unknown]`

        - `name: string`

          minLength: 1

        - `caller: optional BetaDirectCaller or BetaServerToolCaller or BetaServerToolCaller20260120`

          - `BetaDirectCaller object`

            Tool invocation directly from the model.

            - `type: "direct"`

          - `BetaServerToolCaller object`

            Tool invocation generated by a server-side tool.

            - `type: "code_execution_20250825"`

            - `tool_id: string`

              pattern: ^srvtoolu_[a-zA-Z0-9_]+$

          - `BetaServerToolCaller20260120 object`

            - `type: "code_execution_20260120"`

            - `tool_id: string`

              pattern: ^srvtoolu_[a-zA-Z0-9_]+$

        - `toolset_name: optional string or null`

          For a toolset member tool_use, the toolset family.

          minLength: 1, maxLength: 64, pattern: ^[a-zA-Z0-9_-]+$

      - `BetaServerToolUseBlock object`

        - `type: "server_tool_use"`

          default: server_tool_use

        - `id: string`

          pattern: ^srvtoolu_[a-zA-Z0-9_]+$

        - `input: map[unknown]`

        - `name: "advisor" or "web_search" or "web_fetch" or 5 more`

          - `"advisor"`

          - `"web_search"`

          - `"web_fetch"`

          - `"code_execution"`

          - `"bash_code_execution"`

          - `"text_editor_code_execution"`

          - `"tool_search_tool_regex"`

          - `"tool_search_tool_bm25"`

        - `caller: optional BetaDirectCaller or BetaServerToolCaller or BetaServerToolCaller20260120`

          - `BetaDirectCaller object`

            Tool invocation directly from the model.

          - `BetaServerToolCaller object`

            Tool invocation generated by a server-side tool.

          - `BetaServerToolCaller20260120 object`

      - `BetaWebSearchToolResultBlock object`

        - `type: "web_search_tool_result"`

          default: web_search_tool_result

        - `content: BetaWebSearchToolResultBlockContent`

          - `BetaWebSearchToolResultErrorObject object`

            - `type: "web_search_tool_result_error"`

              default: web_search_tool_result_error

            - `error_code: BetaWebSearchToolResultErrorCode`

              - `"invalid_tool_input"`

              - `"unavailable"`

              - `"max_uses_exceeded"`

              - `"too_many_requests"`

              - `"query_too_long"`

              - `"request_too_large"`

          - `array of BetaWebSearchResultBlock`

            - `type: "web_search_result"`

              default: web_search_result

            - `encrypted_content: string`

            - `page_age: string or null`

            - `title: string`

            - `url: string`

        - `tool_use_id: string`

          pattern: ^srvtoolu_[a-zA-Z0-9_]+$

        - `caller: optional BetaDirectCaller or BetaServerToolCaller or BetaServerToolCaller20260120`

          - `BetaDirectCaller object`

            Tool invocation directly from the model.

          - `BetaServerToolCaller object`

            Tool invocation generated by a server-side tool.

          - `BetaServerToolCaller20260120 object`

      - `BetaWebFetchToolResultBlock object`

        - `type: "web_fetch_tool_result"`

          default: web_fetch_tool_result

        - `content: BetaWebFetchToolResultErrorBlock or BetaWebFetchBlock`

          - `BetaWebFetchToolResultErrorBlock object`

            - `type: "web_fetch_tool_result_error"`

              default: web_fetch_tool_result_error

            - `error_code: BetaWebFetchToolResultErrorCode`

              - `"invalid_tool_input"`

              - `"url_too_long"`

              - `"url_not_allowed"`

              - `"url_not_in_prior_context"`

              - `"url_not_accessible"`

              - `"unsupported_content_type"`

              - `"too_many_requests"`

              - `"max_uses_exceeded"`

              - `"unavailable"`

              - `"content_too_large"`

          - `BetaWebFetchBlock object`

            - `type: "web_fetch_result"`

              default: web_fetch_result

            - `content: BetaDocumentBlock`

              - `type: "document"`

                default: document

              - `citations: BetaCitationConfig or null`

                Citation configuration for the document

                - `enabled: boolean`

                  default: false

              - `source: BetaBase64PDFSource or BetaPlainTextSource`

                - `BetaBase64PDFSource object`

                  - `type: "base64"`

                  - `data: string`

                    format: byte

                  - `media_type: "application/pdf"`

                - `BetaPlainTextSource object`

                  - `type: "text"`

                  - `data: string`

                  - `media_type: "text/plain"`

              - `title: string or null`

                The title of the document

            - `retrieved_at: string or null`

              ISO 8601 timestamp when the content was retrieved

            - `url: string`

              Fetched content URL

        - `tool_use_id: string`

          pattern: ^srvtoolu_[a-zA-Z0-9_]+$

        - `caller: optional BetaDirectCaller or BetaServerToolCaller or BetaServerToolCaller20260120`

          - `BetaDirectCaller object`

            Tool invocation directly from the model.

          - `BetaServerToolCaller object`

            Tool invocation generated by a server-side tool.

          - `BetaServerToolCaller20260120 object`

      - `BetaAdvisorToolResultBlock object`

        - `type: "advisor_tool_result"`

          default: advisor_tool_result

        - `content: BetaAdvisorToolResultErrorObject or BetaAdvisorResultBlock or BetaAdvisorRedactedResultBlock`

          - `BetaAdvisorToolResultErrorObject object`

            - `type: "advisor_tool_result_error"`

              default: advisor_tool_result_error

            - `error_code: "max_uses_exceeded" or "prompt_too_long" or "too_many_requests" or 4 more`

              - `"max_uses_exceeded"`

              - `"prompt_too_long"`

              - `"too_many_requests"`

              - `"overloaded"`

              - `"unavailable"`

              - `"execution_time_exceeded"`

              - `"model_not_found"`

          - `BetaAdvisorResultBlock object`

            - `type: "advisor_result"`

              default: advisor_result

            - `stop_reason: string or null`

              The advisor sub-inference's stop reason (same values as the top-level message `stop_reason`). `max_tokens` indicates the advisor's output was truncated at the tool's `max_tokens` value or the advisor model's policy cap.

            - `text: string`

          - `BetaAdvisorRedactedResultBlock object`

            - `type: "advisor_redacted_result"`

              default: advisor_redacted_result

            - `encrypted_content: string`

              Opaque blob containing the advisor's output. Round-trip verbatim; do not inspect or modify.

            - `stop_reason: string or null`

              The advisor sub-inference's stop reason (same values as the top-level message `stop_reason`).

        - `tool_use_id: string`

          pattern: ^srvtoolu_[a-zA-Z0-9_]+$

      - `BetaCodeExecutionToolResultBlock object`

        - `type: "code_execution_tool_result"`

          default: code_execution_tool_result

        - `content: BetaCodeExecutionToolResultBlockContent`

          - `BetaCodeExecutionToolResultErrorObject object`

            - `type: "code_execution_tool_result_error"`

              default: code_execution_tool_result_error

            - `error_code: BetaCodeExecutionToolResultErrorCode`

              - `"invalid_tool_input"`

              - `"unavailable"`

              - `"too_many_requests"`

              - `"execution_time_exceeded"`

          - `BetaCodeExecutionResultBlock object`

            - `type: "code_execution_result"`

              default: code_execution_result

            - `content: array of BetaCodeExecutionOutputBlock`

              - `type: "code_execution_output"`

                default: code_execution_output

              - `file_id: string`

            - `return_code: number`

            - `stderr: string`

            - `stdout: string`

          - `BetaEncryptedCodeExecutionResultBlock object`

            The output and exit code of Python code that Claude ran with the code execution tool, with standard output in encrypted form.

            The API returns this block in place of `code_execution_result` when the code called the web search tool.

            See the [programmatic tool calling guide](https://platform.claude.com/docs/en/agents-and-tools/tool-use/programmatic-tool-calling?sdk=http) to learn more about programmatic tool calling.

            - `type: "encrypted_code_execution_result"`

              default: encrypted_code_execution_result

            - `content: array of BetaCodeExecutionOutputBlock`

              - `type: "code_execution_output"`

                default: code_execution_output

              - `file_id: string`

            - `encrypted_stdout: string`

            - `return_code: number`

            - `stderr: string`

        - `tool_use_id: string`

          pattern: ^srvtoolu_[a-zA-Z0-9_]+$

      - `BetaBashCodeExecutionToolResultBlock object`

        - `type: "bash_code_execution_tool_result"`

          default: bash_code_execution_tool_result

        - `content: BetaBashCodeExecutionToolResultErrorObject or BetaBashCodeExecutionResultBlock`

          - `BetaBashCodeExecutionToolResultErrorObject object`

            - `type: "bash_code_execution_tool_result_error"`

              default: bash_code_execution_tool_result_error

            - `error_code: "invalid_tool_input" or "unavailable" or "too_many_requests" or 2 more`

              - `"invalid_tool_input"`

              - `"unavailable"`

              - `"too_many_requests"`

              - `"execution_time_exceeded"`

              - `"output_file_too_large"`

          - `BetaBashCodeExecutionResultBlock object`

            - `type: "bash_code_execution_result"`

              default: bash_code_execution_result

            - `content: array of BetaBashCodeExecutionOutputBlock`

              - `type: "bash_code_execution_output"`

                default: bash_code_execution_output

              - `file_id: string`

            - `return_code: number`

            - `stderr: string`

            - `stdout: string`

        - `tool_use_id: string`

          pattern: ^srvtoolu_[a-zA-Z0-9_]+$

      - `BetaTextEditorCodeExecutionToolResultBlock object`

        - `type: "text_editor_code_execution_tool_result"`

          default: text_editor_code_execution_tool_result

        - `content: BetaTextEditorCodeExecutionToolResultErrorObject or BetaTextEditorCodeExecutionViewResultBlock or BetaTextEditorCodeExecutionCreateResultBlock or BetaTextEditorCodeExecutionStrReplaceResultBlock`

          - `BetaTextEditorCodeExecutionToolResultErrorObject object`

            - `type: "text_editor_code_execution_tool_result_error"`

              default: text_editor_code_execution_tool_result_error

            - `error_code: "invalid_tool_input" or "unavailable" or "too_many_requests" or 2 more`

              - `"invalid_tool_input"`

              - `"unavailable"`

              - `"too_many_requests"`

              - `"execution_time_exceeded"`

              - `"file_not_found"`

            - `error_message: string or null`

          - `BetaTextEditorCodeExecutionViewResultBlock object`

            - `type: "text_editor_code_execution_view_result"`

              default: text_editor_code_execution_view_result

            - `content: string`

            - `file_type: "text" or "image" or "pdf"`

              - `"text"`

              - `"image"`

              - `"pdf"`

            - `num_lines: number or null`

            - `start_line: number or null`

            - `total_lines: number or null`

          - `BetaTextEditorCodeExecutionCreateResultBlock object`

            - `type: "text_editor_code_execution_create_result"`

              default: text_editor_code_execution_create_result

            - `is_file_update: boolean`

          - `BetaTextEditorCodeExecutionStrReplaceResultBlock object`

            - `type: "text_editor_code_execution_str_replace_result"`

              default: text_editor_code_execution_str_replace_result

            - `lines: array of string or null`

            - `new_lines: number or null`

            - `new_start: number or null`

            - `old_lines: number or null`

            - `old_start: number or null`

        - `tool_use_id: string`

          pattern: ^srvtoolu_[a-zA-Z0-9_]+$

      - `BetaToolSearchToolResultBlock object`

        - `type: "tool_search_tool_result"`

          default: tool_search_tool_result

        - `content: BetaToolSearchToolResultErrorObject or BetaToolSearchToolSearchResultBlock`

          - `BetaToolSearchToolResultErrorObject object`

            - `type: "tool_search_tool_result_error"`

              default: tool_search_tool_result_error

            - `error_code: "invalid_tool_input" or "unavailable" or "too_many_requests" or "execution_time_exceeded"`

              - `"invalid_tool_input"`

              - `"unavailable"`

              - `"too_many_requests"`

              - `"execution_time_exceeded"`

            - `error_message: string or null`

          - `BetaToolSearchToolSearchResultBlock object`

            - `type: "tool_search_tool_search_result"`

              default: tool_search_tool_search_result

            - `tool_references: array of BetaToolReferenceBlock`

              - `type: "tool_reference"`

                default: tool_reference

              - `tool_name: string`

                minLength: 1, maxLength: 256, pattern: ^[a-zA-Z0-9_-]{1,256}$

        - `tool_use_id: string`

          pattern: ^srvtoolu_[a-zA-Z0-9_]+$

      - `BetaMCPToolUseBlock object`

        - `type: "mcp_tool_use"`

          default: mcp_tool_use

        - `id: string`

          pattern: ^[a-zA-Z0-9_-]+$

        - `input: map[unknown]`

        - `name: string`

          The name of the MCP tool

        - `server_name: string`

          The name of the MCP server

      - `BetaMCPToolResultBlock object`

        - `type: "mcp_tool_result"`

          default: mcp_tool_result

        - `content: string or array of BetaMCPToolResultContent`

          - `string`

          - `BetaMCPToolResultBlockContent = array of BetaMCPToolResultContent`

            - `BetaTextBlock object`

            - `BetaMCPToolResultImageBlock object`

              An image that an MCP tool returned. A `text` block takes the place of an image that is left out.

              - `type: "image"`

                default: image

              - `source: BetaBase64ImageSource`

                The image's media type and base64 data.

                - `BetaBase64ImageSource object`

                  - `type: "base64"`

                  - `data: string`

                    format: byte

                  - `media_type: "image/jpeg" or "image/png" or "image/gif" or "image/webp"`

                    - `"image/jpeg"`

                    - `"image/png"`

                    - `"image/gif"`

                    - `"image/webp"`

        - `is_error: boolean`

          default: false

        - `tool_use_id: string`

          pattern: ^[a-zA-Z0-9_-]+$

      - `BetaContainerUploadBlock object`

        Response model for a file uploaded to the container.

        - `type: "container_upload"`

          default: container_upload

        - `file_id: string`

      - `BetaCompactionBlock object`

        A summary that stands in for the messages it summarizes.

        A block that carries a `signature` (the compact-2026-09-04 beta) never has
        null content. A block without a `signature` has null content when no
        summary was produced. A block with null content can be sent back as
        returned, and the server ignores it.

        - `type: "compaction"`

          default: compaction

        - `content: string or null`

          The summary text, or null when no summary was produced. Never null on a block that carries a `signature`.

        - `encrypted_content: string or null`

          Opaque metadata from prior compaction, to be round-tripped verbatim

        - `signature: optional string or null`

          Signature over the summary, to be sent back with the block verbatim

        - `tool_changes: optional array of BetaResponseToolAdditionBlock or BetaResponseToolRemovalBlock or null`

          Under compact-2026-09-04, the `tool_addition` and `tool_removal` blocks that take the request's `tools` to the tool set in effect when the summarized messages end. Absent, never `[]`, when those messages held no tool block or the server did not record the changes. The request's `tools` then apply after the summary, and a caller that still needs the changes sends them itself in a `role: "system"` message after the block. Send the block back unchanged. `null` and `[]` sent back mean absent.

          - `BetaResponseToolAdditionBlock object`

            An entry of a `compaction` block's `tool_changes`: a tool the
            compacted range made available, as a reference to a `tools` entry or
            MCP toolset, or as the tool definition in effect at the end of the
            range, by value. Send it back unchanged.

            - `type: "tool_addition"`

              default: tool_addition

            - `tool: BetaResponseToolChangeToolReference or BetaResponseToolChangeMCPToolReference or BetaResponseToolChangeMCPToolsetReference or BetaToolChangeToolDefinition`

              The tool made available: a reference to a `tools` entry or MCP toolset, or a `tool_definition` carrying the definition by value.

              - `BetaResponseToolChangeToolReference object`

                Reference to a single tool, by the name the model uses to call it, as
                a `compaction` block's `tool_changes` entry reports it: a tool
                declared in `tools` or defined by an earlier `tool_addition` block.
                Send it back unchanged with the block.

                - `type: "tool_reference"`

                  default: tool_reference

                - `name: string`

              - `BetaResponseToolChangeMCPToolReference object`

                Reference to a single MCP tool, by its server and its name on that
                server, as a `compaction` block's `tool_changes` entry reports it.
                Send it back unchanged with the block.

                - `type: "mcp_tool_reference"`

                  default: mcp_tool_reference

                - `name: string`

                - `server_name: string`

              - `BetaResponseToolChangeMCPToolsetReference object`

                Reference to every tool in the named MCP server's toolset, as a
                `compaction` block's `tool_changes` entry reports it. Send it back
                unchanged with the block.

                - `type: "mcp_toolset_reference"`

                  default: mcp_toolset_reference

                - `server_name: string`

              - `BetaToolChangeToolDefinition object`

                A tool defined by value, as a `compaction` block's `tool_changes` entry
                reports it: `definition` is the tool's definition as it was sent, in the
                form of a `tools` entry, without `cache_control`. Send it back unchanged
                with the block.

                - `type: "tool_definition"`

                  default: tool_definition

                - `definition: BetaResponseToolUnion`

                  - `BetaResponseTool object`

                    A custom tool definition, as sent.

                    - `type: optional "custom" or null`

                    - `input_schema: BetaResponseToolInputSchema`

                      [JSON schema](https://json-schema.org/draft/2020-12) for this tool's input.

                      This defines the shape of the `input` that your tool accepts and that the model will produce.

                      - `type: "object"`

                      - `properties: optional map[unknown] or null`

                      - `required: optional array of string or null`

                    - `name: string`

                      Name of the tool.

                      This is how the tool will be called by the model and in `tool_use` blocks.

                      minLength: 1, maxLength: 128, pattern: ^[a-zA-Z0-9_-]{1,128}$

                    - `allowed_callers: optional array of "direct" or "code_execution_20250825" or "code_execution_20260120" or "code_execution_20260521"`

                      - `"direct"`

                      - `"code_execution_20250825"`

                      - `"code_execution_20260120"`

                      - `"code_execution_20260521"`

                    - `defer_loading: optional boolean`

                      If true, tool will not be included in initial system prompt. Only loaded when returned via tool_reference from tool search.

                    - `description: optional string`

                      Description of what this tool does.

                      Tool descriptions should be as detailed as possible. The more information that the model has about what the tool is and how to use it, the better it will perform. You can use natural language descriptions to reinforce important aspects of the tool input JSON schema.

                    - `eager_input_streaming: optional boolean or null`

                      Enable eager input streaming for this tool. When true, tool input parameters will be streamed incrementally as they are generated, and types will be inferred on-the-fly rather than buffering the full JSON output. When false, streaming is disabled for this tool even if the fine-grained-tool-streaming beta is active. When null (default), uses the default behavior based on beta headers.

                    - `input_examples: optional array of map[unknown]`

                    - `strict: optional boolean`

                      When true, guarantees schema validation on tool names and inputs

                  - `BetaToolBash20241022 object`

                    - `type: "bash_20241022"`

                    - `name: "bash"`

                      Name of the tool.

                      This is how the tool will be called by the model and in `tool_use` blocks.

                    - `allowed_callers: optional array of "direct" or "code_execution_20250825" or "code_execution_20260120" or "code_execution_20260521"`

                      - `"direct"`

                      - `"code_execution_20250825"`

                      - `"code_execution_20260120"`

                      - `"code_execution_20260521"`

                    - `cache_control: optional BetaCacheControlEphemeral or null`

                      Create a cache control breakpoint at this content block.

                      - `type: "ephemeral"`

                      - `ttl: optional "5m" or "1h"`

                        The time-to-live for the cache control breakpoint.

                        This may be one the following values:

                        - `5m`: 5 minutes
                        - `1h`: 1 hour

                        Defaults to `5m`. See [prompt caching pricing](https://platform.claude.com/docs/en/build-with-claude/prompt-caching?sdk=http) for details.

                        - `"5m"`

                        - `"1h"`

                    - `defer_loading: optional boolean`

                      If true, tool will not be included in initial system prompt. Only loaded when returned via tool_reference from tool search.

                    - `input_examples: optional array of map[unknown]`

                    - `strict: optional boolean`

                      When true, guarantees schema validation on tool names and inputs

                  - `BetaToolBash20250124 object`

                    - `type: "bash_20250124"`

                    - `name: "bash"`

                      Name of the tool.

                      This is how the tool will be called by the model and in `tool_use` blocks.

                    - `allowed_callers: optional array of "direct" or "code_execution_20250825" or "code_execution_20260120" or "code_execution_20260521"`

                      - `"direct"`

                      - `"code_execution_20250825"`

                      - `"code_execution_20260120"`

                      - `"code_execution_20260521"`

                    - `cache_control: optional BetaCacheControlEphemeral or null`

                      Create a cache control breakpoint at this content block.

                    - `defer_loading: optional boolean`

                      If true, tool will not be included in initial system prompt. Only loaded when returned via tool_reference from tool search.

                    - `input_examples: optional array of map[unknown]`

                    - `strict: optional boolean`

                      When true, guarantees schema validation on tool names and inputs

                  - `BetaCodeExecutionTool20250522 object`

                    - `type: "code_execution_20250522"`

                    - `name: "code_execution"`

                      Name of the tool.

                      This is how the tool will be called by the model and in `tool_use` blocks.

                    - `allowed_callers: optional array of "direct" or "code_execution_20250825" or "code_execution_20260120" or "code_execution_20260521"`

                      - `"direct"`

                      - `"code_execution_20250825"`

                      - `"code_execution_20260120"`

                      - `"code_execution_20260521"`

                    - `cache_control: optional BetaCacheControlEphemeral or null`

                      Create a cache control breakpoint at this content block.

                    - `defer_loading: optional boolean`

                      If true, tool will not be included in initial system prompt. Only loaded when returned via tool_reference from tool search.

                    - `strict: optional boolean`

                      When true, guarantees schema validation on tool names and inputs

                  - `BetaCodeExecutionTool20250825 object`

                    - `type: "code_execution_20250825"`

                    - `name: "code_execution"`

                      Name of the tool.

                      This is how the tool will be called by the model and in `tool_use` blocks.

                    - `allowed_callers: optional array of "direct" or "code_execution_20250825" or "code_execution_20260120" or "code_execution_20260521"`

                      - `"direct"`

                      - `"code_execution_20250825"`

                      - `"code_execution_20260120"`

                      - `"code_execution_20260521"`

                    - `cache_control: optional BetaCacheControlEphemeral or null`

                      Create a cache control breakpoint at this content block.

                    - `defer_loading: optional boolean`

                      If true, tool will not be included in initial system prompt. Only loaded when returned via tool_reference from tool search.

                    - `strict: optional boolean`

                      When true, guarantees schema validation on tool names and inputs

                  - `BetaCodeExecutionTool20260120 object`

                    A `tools` entry for the code execution tool, version `code_execution_20260120`. It adds REPL state persistence to version `code_execution_20250825`.

                    REPL state persistence applies with programmatic tool calling. With it, the Python interpreter state, such as variable bindings, persists across requests that reuse the container.

                    See the [code execution tool guide](https://platform.claude.com/docs/en/agents-and-tools/tool-use/code-execution-tool?sdk=http#tool-versions) to learn what each tool version adds.

                    - `type: "code_execution_20260120"`

                    - `name: "code_execution"`

                      Name of the tool.

                      This is how the tool will be called by the model and in `tool_use` blocks.

                    - `allowed_callers: optional array of "direct" or "code_execution_20250825" or "code_execution_20260120" or "code_execution_20260521"`

                      - `"direct"`

                      - `"code_execution_20250825"`

                      - `"code_execution_20260120"`

                      - `"code_execution_20260521"`

                    - `cache_control: optional BetaCacheControlEphemeral or null`

                      Create a cache control breakpoint at this content block.

                    - `defer_loading: optional boolean`

                      If true, tool will not be included in initial system prompt. Only loaded when returned via tool_reference from tool search.

                    - `strict: optional boolean`

                      When true, guarantees schema validation on tool names and inputs

                  - `BetaCodeExecutionTool20260521 object`

                    Code execution tool with REPL state persistence.

                    - `type: "code_execution_20260521"`

                    - `name: "code_execution"`

                      Name of the tool.

                      This is how the tool will be called by the model and in `tool_use` blocks.

                    - `allowed_callers: optional array of "direct" or "code_execution_20250825" or "code_execution_20260120" or "code_execution_20260521"`

                      - `"direct"`

                      - `"code_execution_20250825"`

                      - `"code_execution_20260120"`

                      - `"code_execution_20260521"`

                    - `cache_control: optional BetaCacheControlEphemeral or null`

                      Create a cache control breakpoint at this content block.

                    - `defer_loading: optional boolean`

                      If true, tool will not be included in initial system prompt. Only loaded when returned via tool_reference from tool search.

                    - `strict: optional boolean`

                      When true, guarantees schema validation on tool names and inputs

                  - `BetaBrowserToolset20260801 object`

                    The browser toolset: a single `tools[]` entry (carrying no
                    `name`) that declares the browser tool family. The model is served
                    the family's tool with any members disabled via `configs` removed
                    from its schema.

                    - `type: "browser_toolset_20260801"`

                    - `cache_control: optional BetaCacheControlEphemeral or null`

                      Create a cache control breakpoint at this content block.

                    - `configs: optional BetaBrowserToolsetConfigs or null`

                      Sparse per-member overrides, keyed by member name. Absent, null, and {} are equivalent; a member's defaults apply wherever its key is absent.

                      - `type: optional BetaBrowserTypeConfig or null`

                        `type`'s config overrides.

                        - `defer_loading: optional boolean or null`

                          Defer loading for this member. Must resolve to the same value on every enabled member of the toolset.

                        - `enabled: optional boolean or null`

                          Whether this member is offered to the model. Default is per member, per the toolset's documentation. A member whose enabled resolves false is withheld from the served schema.

                      - `close_tab: optional BetaBrowserCloseTabConfig or null`

                        `close_tab`'s config overrides.

                        - `defer_loading: optional boolean or null`

                          Defer loading for this member. Must resolve to the same value on every enabled member of the toolset.

                        - `enabled: optional boolean or null`

                          Whether this member is offered to the model. Default is per member, per the toolset's documentation. A member whose enabled resolves false is withheld from the served schema.

                      - `double_click: optional BetaBrowserDoubleClickConfig or null`

                        `double_click`'s config overrides.

                        - `defer_loading: optional boolean or null`

                          Defer loading for this member. Must resolve to the same value on every enabled member of the toolset.

                        - `enabled: optional boolean or null`

                          Whether this member is offered to the model. Default is per member, per the toolset's documentation. A member whose enabled resolves false is withheld from the served schema.

                      - `file_upload: optional BetaBrowserFileUploadConfig or null`

                        `file_upload`'s config overrides.

                        - `defer_loading: optional boolean or null`

                          Defer loading for this member. Must resolve to the same value on every enabled member of the toolset.

                        - `enabled: optional boolean or null`

                          Whether this member is offered to the model. Default is per member, per the toolset's documentation. A member whose enabled resolves false is withheld from the served schema.

                      - `find: optional BetaBrowserFindConfig or null`

                        `find`'s config overrides.

                        - `defer_loading: optional boolean or null`

                          Defer loading for this member. Must resolve to the same value on every enabled member of the toolset.

                        - `enabled: optional boolean or null`

                          Whether this member is offered to the model. Default is per member, per the toolset's documentation. A member whose enabled resolves false is withheld from the served schema.

                      - `form_input: optional BetaBrowserFormInputConfig or null`

                        `form_input`'s config overrides.

                        - `defer_loading: optional boolean or null`

                          Defer loading for this member. Must resolve to the same value on every enabled member of the toolset.

                        - `enabled: optional boolean or null`

                          Whether this member is offered to the model. Default is per member, per the toolset's documentation. A member whose enabled resolves false is withheld from the served schema.

                      - `get_page_text: optional BetaBrowserGetPageTextConfig or null`

                        `get_page_text`'s config overrides.

                        - `defer_loading: optional boolean or null`

                          Defer loading for this member. Must resolve to the same value on every enabled member of the toolset.

                        - `enabled: optional boolean or null`

                          Whether this member is offered to the model. Default is per member, per the toolset's documentation. A member whose enabled resolves false is withheld from the served schema.

                      - `hold_key: optional BetaBrowserHoldKeyConfig or null`

                        `hold_key`'s config overrides.

                        - `defer_loading: optional boolean or null`

                          Defer loading for this member. Must resolve to the same value on every enabled member of the toolset.

                        - `enabled: optional boolean or null`

                          Whether this member is offered to the model. Default is per member, per the toolset's documentation. A member whose enabled resolves false is withheld from the served schema.

                      - `hover: optional BetaBrowserHoverConfig or null`

                        `hover`'s config overrides.

                        - `defer_loading: optional boolean or null`

                          Defer loading for this member. Must resolve to the same value on every enabled member of the toolset.

                        - `enabled: optional boolean or null`

                          Whether this member is offered to the model. Default is per member, per the toolset's documentation. A member whose enabled resolves false is withheld from the served schema.

                      - `javascript_exec: optional BetaBrowserJavaScriptExecConfig or null`

                        `javascript_exec`'s config overrides.

                        - `defer_loading: optional boolean or null`

                          Defer loading for this member. Must resolve to the same value on every enabled member of the toolset.

                        - `enabled: optional boolean or null`

                          Whether this member is offered to the model. Default is per member, per the toolset's documentation. A member whose enabled resolves false is withheld from the served schema.

                      - `key: optional BetaBrowserKeyConfig or null`

                        `key`'s config overrides.

                        - `defer_loading: optional boolean or null`

                          Defer loading for this member. Must resolve to the same value on every enabled member of the toolset.

                        - `enabled: optional boolean or null`

                          Whether this member is offered to the model. Default is per member, per the toolset's documentation. A member whose enabled resolves false is withheld from the served schema.

                      - `left_click: optional BetaBrowserLeftClickConfig or null`

                        `left_click`'s config overrides.

                        - `defer_loading: optional boolean or null`

                          Defer loading for this member. Must resolve to the same value on every enabled member of the toolset.

                        - `enabled: optional boolean or null`

                          Whether this member is offered to the model. Default is per member, per the toolset's documentation. A member whose enabled resolves false is withheld from the served schema.

                      - `left_click_drag: optional BetaBrowserLeftClickDragConfig or null`

                        `left_click_drag`'s config overrides.

                        - `defer_loading: optional boolean or null`

                          Defer loading for this member. Must resolve to the same value on every enabled member of the toolset.

                        - `enabled: optional boolean or null`

                          Whether this member is offered to the model. Default is per member, per the toolset's documentation. A member whose enabled resolves false is withheld from the served schema.

                      - `left_mouse_down: optional BetaBrowserLeftMouseDownConfig or null`

                        `left_mouse_down`'s config overrides.

                        - `defer_loading: optional boolean or null`

                          Defer loading for this member. Must resolve to the same value on every enabled member of the toolset.

                        - `enabled: optional boolean or null`

                          Whether this member is offered to the model. Default is per member, per the toolset's documentation. A member whose enabled resolves false is withheld from the served schema.

                      - `left_mouse_up: optional BetaBrowserLeftMouseUpConfig or null`

                        `left_mouse_up`'s config overrides.

                        - `defer_loading: optional boolean or null`

                          Defer loading for this member. Must resolve to the same value on every enabled member of the toolset.

                        - `enabled: optional boolean or null`

                          Whether this member is offered to the model. Default is per member, per the toolset's documentation. A member whose enabled resolves false is withheld from the served schema.

                      - `list_tabs: optional BetaBrowserListTabsConfig or null`

                        `list_tabs`'s config overrides.

                        - `defer_loading: optional boolean or null`

                          Defer loading for this member. Must resolve to the same value on every enabled member of the toolset.

                        - `enabled: optional boolean or null`

                          Whether this member is offered to the model. Default is per member, per the toolset's documentation. A member whose enabled resolves false is withheld from the served schema.

                      - `middle_click: optional BetaBrowserMiddleClickConfig or null`

                        `middle_click`'s config overrides.

                        - `defer_loading: optional boolean or null`

                          Defer loading for this member. Must resolve to the same value on every enabled member of the toolset.

                        - `enabled: optional boolean or null`

                          Whether this member is offered to the model. Default is per member, per the toolset's documentation. A member whose enabled resolves false is withheld from the served schema.

                      - `mouse_move: optional BetaBrowserMouseMoveConfig or null`

                        `mouse_move`'s config overrides.

                        - `defer_loading: optional boolean or null`

                          Defer loading for this member. Must resolve to the same value on every enabled member of the toolset.

                        - `enabled: optional boolean or null`

                          Whether this member is offered to the model. Default is per member, per the toolset's documentation. A member whose enabled resolves false is withheld from the served schema.

                      - `navigate: optional BetaBrowserNavigateConfig or null`

                        `navigate`'s config overrides.

                        - `defer_loading: optional boolean or null`

                          Defer loading for this member. Must resolve to the same value on every enabled member of the toolset.

                        - `enabled: optional boolean or null`

                          Whether this member is offered to the model. Default is per member, per the toolset's documentation. A member whose enabled resolves false is withheld from the served schema.

                      - `new_tab: optional BetaBrowserNewTabConfig or null`

                        `new_tab`'s config overrides.

                        - `defer_loading: optional boolean or null`

                          Defer loading for this member. Must resolve to the same value on every enabled member of the toolset.

                        - `enabled: optional boolean or null`

                          Whether this member is offered to the model. Default is per member, per the toolset's documentation. A member whose enabled resolves false is withheld from the served schema.

                      - `read_console: optional BetaBrowserReadConsoleConfig or null`

                        `read_console`'s config overrides.

                        - `defer_loading: optional boolean or null`

                          Defer loading for this member. Must resolve to the same value on every enabled member of the toolset.

                        - `enabled: optional boolean or null`

                          Whether this member is offered to the model. Default is per member, per the toolset's documentation. A member whose enabled resolves false is withheld from the served schema.

                      - `read_network: optional BetaBrowserReadNetworkConfig or null`

                        `read_network`'s config overrides.

                        - `defer_loading: optional boolean or null`

                          Defer loading for this member. Must resolve to the same value on every enabled member of the toolset.

                        - `enabled: optional boolean or null`

                          Whether this member is offered to the model. Default is per member, per the toolset's documentation. A member whose enabled resolves false is withheld from the served schema.

                      - `read_page: optional BetaBrowserReadPageConfig or null`

                        `read_page`'s config overrides.

                        - `defer_loading: optional boolean or null`

                          Defer loading for this member. Must resolve to the same value on every enabled member of the toolset.

                        - `enabled: optional boolean or null`

                          Whether this member is offered to the model. Default is per member, per the toolset's documentation. A member whose enabled resolves false is withheld from the served schema.

                      - `right_click: optional BetaBrowserRightClickConfig or null`

                        `right_click`'s config overrides.

                        - `defer_loading: optional boolean or null`

                          Defer loading for this member. Must resolve to the same value on every enabled member of the toolset.

                        - `enabled: optional boolean or null`

                          Whether this member is offered to the model. Default is per member, per the toolset's documentation. A member whose enabled resolves false is withheld from the served schema.

                      - `screenshot: optional BetaBrowserScreenshotConfig or null`

                        `screenshot`'s config overrides.

                        - `defer_loading: optional boolean or null`

                          Defer loading for this member. Must resolve to the same value on every enabled member of the toolset.

                        - `enabled: optional boolean or null`

                          Whether this member is offered to the model. Default is per member, per the toolset's documentation. A member whose enabled resolves false is withheld from the served schema.

                      - `scroll: optional BetaBrowserScrollConfig or null`

                        `scroll`'s config overrides.

                        - `defer_loading: optional boolean or null`

                          Defer loading for this member. Must resolve to the same value on every enabled member of the toolset.

                        - `enabled: optional boolean or null`

                          Whether this member is offered to the model. Default is per member, per the toolset's documentation. A member whose enabled resolves false is withheld from the served schema.

                      - `scroll_to: optional BetaBrowserScrollToConfig or null`

                        `scroll_to`'s config overrides.

                        - `defer_loading: optional boolean or null`

                          Defer loading for this member. Must resolve to the same value on every enabled member of the toolset.

                        - `enabled: optional boolean or null`

                          Whether this member is offered to the model. Default is per member, per the toolset's documentation. A member whose enabled resolves false is withheld from the served schema.

                      - `switch_tab: optional BetaBrowserSwitchTabConfig or null`

                        `switch_tab`'s config overrides.

                        - `defer_loading: optional boolean or null`

                          Defer loading for this member. Must resolve to the same value on every enabled member of the toolset.

                        - `enabled: optional boolean or null`

                          Whether this member is offered to the model. Default is per member, per the toolset's documentation. A member whose enabled resolves false is withheld from the served schema.

                      - `triple_click: optional BetaBrowserTripleClickConfig or null`

                        `triple_click`'s config overrides.

                        - `defer_loading: optional boolean or null`

                          Defer loading for this member. Must resolve to the same value on every enabled member of the toolset.

                        - `enabled: optional boolean or null`

                          Whether this member is offered to the model. Default is per member, per the toolset's documentation. A member whose enabled resolves false is withheld from the served schema.

                      - `wait: optional BetaBrowserWaitConfig or null`

                        `wait`'s config overrides.

                        - `defer_loading: optional boolean or null`

                          Defer loading for this member. Must resolve to the same value on every enabled member of the toolset.

                        - `enabled: optional boolean or null`

                          Whether this member is offered to the model. Default is per member, per the toolset's documentation. A member whose enabled resolves false is withheld from the served schema.

                      - `zoom: optional BetaBrowserZoomConfig or null`

                        `zoom`'s config overrides.

                        - `defer_loading: optional boolean or null`

                          Defer loading for this member. Must resolve to the same value on every enabled member of the toolset.

                        - `enabled: optional boolean or null`

                          Whether this member is offered to the model. Default is per member, per the toolset's documentation. A member whose enabled resolves false is withheld from the served schema.

                  - `BetaToolComputerUse20241022 object`

                    - `type: "computer_20241022"`

                    - `display_height_px: number`

                      The height of the display in pixels.

                      minimum: 1

                    - `display_width_px: number`

                      The width of the display in pixels.

                      minimum: 1

                    - `name: "computer"`

                      Name of the tool.

                      This is how the tool will be called by the model and in `tool_use` blocks.

                    - `allowed_callers: optional array of "direct" or "code_execution_20250825" or "code_execution_20260120" or "code_execution_20260521"`

                      - `"direct"`

                      - `"code_execution_20250825"`

                      - `"code_execution_20260120"`

                      - `"code_execution_20260521"`

                    - `cache_control: optional BetaCacheControlEphemeral or null`

                      Create a cache control breakpoint at this content block.

                    - `defer_loading: optional boolean`

                      If true, tool will not be included in initial system prompt. Only loaded when returned via tool_reference from tool search.

                    - `display_number: optional number or null`

                      The X11 display number (e.g. 0, 1) for the display.

                      minimum: 0

                    - `input_examples: optional array of map[unknown]`

                    - `strict: optional boolean`

                      When true, guarantees schema validation on tool names and inputs

                  - `BetaMemoryTool20250818 object`

                    - `type: "memory_20250818"`

                    - `name: "memory"`

                      Name of the tool.

                      This is how the tool will be called by the model and in `tool_use` blocks.

                    - `allowed_callers: optional array of "direct" or "code_execution_20250825" or "code_execution_20260120" or "code_execution_20260521"`

                      - `"direct"`

                      - `"code_execution_20250825"`

                      - `"code_execution_20260120"`

                      - `"code_execution_20260521"`

                    - `cache_control: optional BetaCacheControlEphemeral or null`

                      Create a cache control breakpoint at this content block.

                    - `defer_loading: optional boolean`

                      If true, tool will not be included in initial system prompt. Only loaded when returned via tool_reference from tool search.

                    - `input_examples: optional array of map[unknown]`

                    - `strict: optional boolean`

                      When true, guarantees schema validation on tool names and inputs

                  - `BetaToolComputerUse20250124 object`

                    - `type: "computer_20250124"`

                    - `display_height_px: number`

                      The height of the display in pixels.

                      minimum: 1

                    - `display_width_px: number`

                      The width of the display in pixels.

                      minimum: 1

                    - `name: "computer"`

                      Name of the tool.

                      This is how the tool will be called by the model and in `tool_use` blocks.

                    - `allowed_callers: optional array of "direct" or "code_execution_20250825" or "code_execution_20260120" or "code_execution_20260521"`

                      - `"direct"`

                      - `"code_execution_20250825"`

                      - `"code_execution_20260120"`

                      - `"code_execution_20260521"`

                    - `cache_control: optional BetaCacheControlEphemeral or null`

                      Create a cache control breakpoint at this content block.

                    - `defer_loading: optional boolean`

                      If true, tool will not be included in initial system prompt. Only loaded when returned via tool_reference from tool search.

                    - `display_number: optional number or null`

                      The X11 display number (e.g. 0, 1) for the display.

                      minimum: 0

                    - `input_examples: optional array of map[unknown]`

                    - `strict: optional boolean`

                      When true, guarantees schema validation on tool names and inputs

                  - `BetaToolTextEditor20241022 object`

                    - `type: "text_editor_20241022"`

                    - `name: "str_replace_editor"`

                      Name of the tool.

                      This is how the tool will be called by the model and in `tool_use` blocks.

                    - `allowed_callers: optional array of "direct" or "code_execution_20250825" or "code_execution_20260120" or "code_execution_20260521"`

                      - `"direct"`

                      - `"code_execution_20250825"`

                      - `"code_execution_20260120"`

                      - `"code_execution_20260521"`

                    - `cache_control: optional BetaCacheControlEphemeral or null`

                      Create a cache control breakpoint at this content block.

                    - `defer_loading: optional boolean`

                      If true, tool will not be included in initial system prompt. Only loaded when returned via tool_reference from tool search.

                    - `input_examples: optional array of map[unknown]`

                    - `strict: optional boolean`

                      When true, guarantees schema validation on tool names and inputs

                  - `BetaToolComputerUse20251124 object`

                    - `type: "computer_20251124"`

                    - `display_height_px: number`

                      The height of the display in pixels.

                      minimum: 1

                    - `display_width_px: number`

                      The width of the display in pixels.

                      minimum: 1

                    - `name: "computer"`

                      Name of the tool.

                      This is how the tool will be called by the model and in `tool_use` blocks.

                    - `allowed_callers: optional array of "direct" or "code_execution_20250825" or "code_execution_20260120" or "code_execution_20260521"`

                      - `"direct"`

                      - `"code_execution_20250825"`

                      - `"code_execution_20260120"`

                      - `"code_execution_20260521"`

                    - `cache_control: optional BetaCacheControlEphemeral or null`

                      Create a cache control breakpoint at this content block.

                    - `defer_loading: optional boolean`

                      If true, tool will not be included in initial system prompt. Only loaded when returned via tool_reference from tool search.

                    - `display_number: optional number or null`

                      The X11 display number (e.g. 0, 1) for the display.

                      minimum: 0

                    - `enable_zoom: optional boolean`

                      Whether to enable an action to take a zoomed-in screenshot of the screen.

                    - `input_examples: optional array of map[unknown]`

                    - `strict: optional boolean`

                      When true, guarantees schema validation on tool names and inputs

                  - `BetaComputerToolset20260801 object`

                    The computer toolset: a single `tools[]` entry (carrying no
                    `name`) that declares the computer tool family. The model is
                    served the family's tool with any members disabled via `configs`
                    removed from its schema. Every member is enabled by default, zoom
                    included. The single-tool options `display_number` and
                    `enable_zoom` are not fields of a toolset entry — it carries only
                    `type`, `configs`, and `cache_control`; zoom is controlled
                    via `configs.zoom.enabled`.

                    - `type: "computer_toolset_20260801"`

                    - `cache_control: optional BetaCacheControlEphemeral or null`

                      Create a cache control breakpoint at this content block.

                    - `configs: optional BetaComputerToolsetConfigs or null`

                      Sparse per-member overrides, keyed by member name. Absent, null, and {} are equivalent; a member's defaults apply wherever its key is absent.

                      - `type: optional BetaComputerTypeConfig or null`

                        `type`'s config overrides.

                        - `defer_loading: optional boolean or null`

                          Defer loading for this member. Must resolve to the same value on every enabled member of the toolset.

                        - `enabled: optional boolean or null`

                          Whether this member is offered to the model. Default is per member, per the toolset's documentation. A member whose enabled resolves false is withheld from the served schema.

                      - `cursor_position: optional BetaComputerCursorPositionConfig or null`

                        `cursor_position`'s config overrides.

                        - `defer_loading: optional boolean or null`

                          Defer loading for this member. Must resolve to the same value on every enabled member of the toolset.

                        - `enabled: optional boolean or null`

                          Whether this member is offered to the model. Default is per member, per the toolset's documentation. A member whose enabled resolves false is withheld from the served schema.

                      - `double_click: optional BetaComputerDoubleClickConfig or null`

                        `double_click`'s config overrides.

                        - `defer_loading: optional boolean or null`

                          Defer loading for this member. Must resolve to the same value on every enabled member of the toolset.

                        - `enabled: optional boolean or null`

                          Whether this member is offered to the model. Default is per member, per the toolset's documentation. A member whose enabled resolves false is withheld from the served schema.

                      - `hold_key: optional BetaComputerHoldKeyConfig or null`

                        `hold_key`'s config overrides.

                        - `defer_loading: optional boolean or null`

                          Defer loading for this member. Must resolve to the same value on every enabled member of the toolset.

                        - `enabled: optional boolean or null`

                          Whether this member is offered to the model. Default is per member, per the toolset's documentation. A member whose enabled resolves false is withheld from the served schema.

                      - `key: optional BetaComputerKeyConfig or null`

                        `key`'s config overrides.

                        - `defer_loading: optional boolean or null`

                          Defer loading for this member. Must resolve to the same value on every enabled member of the toolset.

                        - `enabled: optional boolean or null`

                          Whether this member is offered to the model. Default is per member, per the toolset's documentation. A member whose enabled resolves false is withheld from the served schema.

                      - `left_click: optional BetaComputerLeftClickConfig or null`

                        `left_click`'s config overrides.

                        - `defer_loading: optional boolean or null`

                          Defer loading for this member. Must resolve to the same value on every enabled member of the toolset.

                        - `enabled: optional boolean or null`

                          Whether this member is offered to the model. Default is per member, per the toolset's documentation. A member whose enabled resolves false is withheld from the served schema.

                      - `left_click_drag: optional BetaComputerLeftClickDragConfig or null`

                        `left_click_drag`'s config overrides.

                        - `defer_loading: optional boolean or null`

                          Defer loading for this member. Must resolve to the same value on every enabled member of the toolset.

                        - `enabled: optional boolean or null`

                          Whether this member is offered to the model. Default is per member, per the toolset's documentation. A member whose enabled resolves false is withheld from the served schema.

                      - `left_mouse_down: optional BetaComputerLeftMouseDownConfig or null`

                        `left_mouse_down`'s config overrides.

                        - `defer_loading: optional boolean or null`

                          Defer loading for this member. Must resolve to the same value on every enabled member of the toolset.

                        - `enabled: optional boolean or null`

                          Whether this member is offered to the model. Default is per member, per the toolset's documentation. A member whose enabled resolves false is withheld from the served schema.

                      - `left_mouse_up: optional BetaComputerLeftMouseUpConfig or null`

                        `left_mouse_up`'s config overrides.

                        - `defer_loading: optional boolean or null`

                          Defer loading for this member. Must resolve to the same value on every enabled member of the toolset.

                        - `enabled: optional boolean or null`

                          Whether this member is offered to the model. Default is per member, per the toolset's documentation. A member whose enabled resolves false is withheld from the served schema.

                      - `middle_click: optional BetaComputerMiddleClickConfig or null`

                        `middle_click`'s config overrides.

                        - `defer_loading: optional boolean or null`

                          Defer loading for this member. Must resolve to the same value on every enabled member of the toolset.

                        - `enabled: optional boolean or null`

                          Whether this member is offered to the model. Default is per member, per the toolset's documentation. A member whose enabled resolves false is withheld from the served schema.

                      - `mouse_move: optional BetaComputerMouseMoveConfig or null`

                        `mouse_move`'s config overrides.

                        - `defer_loading: optional boolean or null`

                          Defer loading for this member. Must resolve to the same value on every enabled member of the toolset.

                        - `enabled: optional boolean or null`

                          Whether this member is offered to the model. Default is per member, per the toolset's documentation. A member whose enabled resolves false is withheld from the served schema.

                      - `right_click: optional BetaComputerRightClickConfig or null`

                        `right_click`'s config overrides.

                        - `defer_loading: optional boolean or null`

                          Defer loading for this member. Must resolve to the same value on every enabled member of the toolset.

                        - `enabled: optional boolean or null`

                          Whether this member is offered to the model. Default is per member, per the toolset's documentation. A member whose enabled resolves false is withheld from the served schema.

                      - `screenshot: optional BetaComputerScreenshotConfig or null`

                        `screenshot`'s config overrides.

                        - `defer_loading: optional boolean or null`

                          Defer loading for this member. Must resolve to the same value on every enabled member of the toolset.

                        - `enabled: optional boolean or null`

                          Whether this member is offered to the model. Default is per member, per the toolset's documentation. A member whose enabled resolves false is withheld from the served schema.

                      - `scroll: optional BetaComputerScrollConfig or null`

                        `scroll`'s config overrides.

                        - `defer_loading: optional boolean or null`

                          Defer loading for this member. Must resolve to the same value on every enabled member of the toolset.

                        - `enabled: optional boolean or null`

                          Whether this member is offered to the model. Default is per member, per the toolset's documentation. A member whose enabled resolves false is withheld from the served schema.

                      - `triple_click: optional BetaComputerTripleClickConfig or null`

                        `triple_click`'s config overrides.

                        - `defer_loading: optional boolean or null`

                          Defer loading for this member. Must resolve to the same value on every enabled member of the toolset.

                        - `enabled: optional boolean or null`

                          Whether this member is offered to the model. Default is per member, per the toolset's documentation. A member whose enabled resolves false is withheld from the served schema.

                      - `wait: optional BetaComputerWaitConfig or null`

                        `wait`'s config overrides.

                        - `defer_loading: optional boolean or null`

                          Defer loading for this member. Must resolve to the same value on every enabled member of the toolset.

                        - `enabled: optional boolean or null`

                          Whether this member is offered to the model. Default is per member, per the toolset's documentation. A member whose enabled resolves false is withheld from the served schema.

                      - `zoom: optional BetaComputerZoomConfig or null`

                        `zoom`'s config overrides.

                        - `defer_loading: optional boolean or null`

                          Defer loading for this member. Must resolve to the same value on every enabled member of the toolset.

                        - `enabled: optional boolean or null`

                          Whether this member is offered to the model. Default is per member, per the toolset's documentation. A member whose enabled resolves false is withheld from the served schema.

                  - `BetaToolTextEditor20250124 object`

                    - `type: "text_editor_20250124"`

                    - `name: "str_replace_editor"`

                      Name of the tool.

                      This is how the tool will be called by the model and in `tool_use` blocks.

                    - `allowed_callers: optional array of "direct" or "code_execution_20250825" or "code_execution_20260120" or "code_execution_20260521"`

                      - `"direct"`

                      - `"code_execution_20250825"`

                      - `"code_execution_20260120"`

                      - `"code_execution_20260521"`

                    - `cache_control: optional BetaCacheControlEphemeral or null`

                      Create a cache control breakpoint at this content block.

                    - `defer_loading: optional boolean`

                      If true, tool will not be included in initial system prompt. Only loaded when returned via tool_reference from tool search.

                    - `input_examples: optional array of map[unknown]`

                    - `strict: optional boolean`

                      When true, guarantees schema validation on tool names and inputs

                  - `BetaToolTextEditor20250429 object`

                    - `type: "text_editor_20250429"`

                    - `name: "str_replace_based_edit_tool"`

                      Name of the tool.

                      This is how the tool will be called by the model and in `tool_use` blocks.

                    - `allowed_callers: optional array of "direct" or "code_execution_20250825" or "code_execution_20260120" or "code_execution_20260521"`

                      - `"direct"`

                      - `"code_execution_20250825"`

                      - `"code_execution_20260120"`

                      - `"code_execution_20260521"`

                    - `cache_control: optional BetaCacheControlEphemeral or null`

                      Create a cache control breakpoint at this content block.

                    - `defer_loading: optional boolean`

                      If true, tool will not be included in initial system prompt. Only loaded when returned via tool_reference from tool search.

                    - `input_examples: optional array of map[unknown]`

                    - `strict: optional boolean`

                      When true, guarantees schema validation on tool names and inputs

                  - `BetaToolTextEditor20250728 object`

                    - `type: "text_editor_20250728"`

                    - `name: "str_replace_based_edit_tool"`

                      Name of the tool.

                      This is how the tool will be called by the model and in `tool_use` blocks.

                    - `allowed_callers: optional array of "direct" or "code_execution_20250825" or "code_execution_20260120" or "code_execution_20260521"`

                      - `"direct"`

                      - `"code_execution_20250825"`

                      - `"code_execution_20260120"`

                      - `"code_execution_20260521"`

                    - `cache_control: optional BetaCacheControlEphemeral or null`

                      Create a cache control breakpoint at this content block.

                    - `defer_loading: optional boolean`

                      If true, tool will not be included in initial system prompt. Only loaded when returned via tool_reference from tool search.

                    - `input_examples: optional array of map[unknown]`

                    - `max_characters: optional number or null`

                      Maximum number of characters to display when viewing a file. If not specified, defaults to displaying the full file.

                      minimum: 1

                    - `strict: optional boolean`

                      When true, guarantees schema validation on tool names and inputs

                  - `BetaWebSearchTool20250305 object`

                    - `type: "web_search_20250305"`

                    - `name: "web_search"`

                      Name of the tool.

                      This is how the tool will be called by the model and in `tool_use` blocks.

                    - `allowed_callers: optional array of "direct" or "code_execution_20250825" or "code_execution_20260120" or "code_execution_20260521"`

                      - `"direct"`

                      - `"code_execution_20250825"`

                      - `"code_execution_20260120"`

                      - `"code_execution_20260521"`

                    - `allowed_domains: optional array of string or null`

                      If provided, only these domains will be included in results. Cannot be used alongside `blocked_domains`.

                    - `blocked_domains: optional array of string or null`

                      If provided, these domains will never appear in results. Cannot be used alongside `allowed_domains`.

                    - `cache_control: optional BetaCacheControlEphemeral or null`

                      Create a cache control breakpoint at this content block.

                    - `defer_loading: optional boolean`

                      If true, tool will not be included in initial system prompt. Only loaded when returned via tool_reference from tool search.

                    - `max_uses: optional number or null`

                      Maximum number of times the tool can be used in the API request.

                      minimum: 1

                    - `strict: optional boolean`

                      When true, guarantees schema validation on tool names and inputs

                    - `user_location: optional BetaUserLocation or null`

                      Parameters for the user's location. Used to provide more relevant search results.

                      - `type: "approximate"`

                      - `city: optional string or null`

                        The city of the user.

                        minLength: 1, maxLength: 255

                      - `country: optional string or null`

                        The two letter [ISO country code](https://en.wikipedia.org/wiki/ISO_3166-1_alpha-2) of the user.

                        minLength: 2, maxLength: 2

                      - `region: optional string or null`

                        The region of the user.

                        minLength: 1, maxLength: 255

                      - `timezone: optional string or null`

                        The [IANA timezone](https://nodatime.org/TimeZones) of the user.

                        minLength: 1, maxLength: 255

                  - `BetaWebFetchTool20250910 object`

                    - `type: "web_fetch_20250910"`

                    - `name: "web_fetch"`

                      Name of the tool.

                      This is how the tool will be called by the model and in `tool_use` blocks.

                    - `allowed_callers: optional array of "direct" or "code_execution_20250825" or "code_execution_20260120" or "code_execution_20260521"`

                      - `"direct"`

                      - `"code_execution_20250825"`

                      - `"code_execution_20260120"`

                      - `"code_execution_20260521"`

                    - `allowed_domains: optional array of string or null`

                      List of domains to allow fetching from

                    - `blocked_domains: optional array of string or null`

                      List of domains to block fetching from

                    - `cache_control: optional BetaCacheControlEphemeral or null`

                      Create a cache control breakpoint at this content block.

                    - `citations: optional BetaCitationsConfigParam or null`

                      Citations configuration for fetched documents. Citations are disabled by default.

                      - `enabled: optional boolean`

                    - `defer_loading: optional boolean`

                      If true, tool will not be included in initial system prompt. Only loaded when returned via tool_reference from tool search.

                    - `max_content_tokens: optional number or null`

                      Maximum number of tokens used by including web page text content in the context. The limit is approximate and does not apply to binary content such as PDFs.

                      minimum: 1

                    - `max_uses: optional number or null`

                      Maximum number of times the tool can be used in the API request.

                      minimum: 1

                    - `strict: optional boolean`

                      When true, guarantees schema validation on tool names and inputs

                    - `url_sources: optional BetaWebFetchURLSources or null`

                      Which sources contribute to the set of URLs the tool may fetch. Omitted means every source.

                      - `client_tool_results: optional BetaWebFetchURLSourceAll or BetaWebFetchURLSourceNone or BetaWebFetchURLSourceOnly or BetaWebFetchURLSourceExcept`

                        Which client tools' results contribute fetchable URLs: "all", "none", or an only or except list of client tool names from tools[].

                        - `BetaWebFetchURLSourceAll object`

                          The `url_sources` variant under which a source contributes in
                          full: every result of the tool filter's source, or all user input.

                          - `type: "all"`

                        - `BetaWebFetchURLSourceNone object`

                          The `url_sources` variant under which a source contributes nothing:
                          no result of the tool filter's source, or no user input.

                          - `type: "none"`

                        - `BetaWebFetchURLSourceOnly object`

                          The tool filter variant under which only the named tools' results
                          contribute.

                          - `type: "only"`

                          - `tools: array of BetaWebFetchURLSourceToolReference`

                            - `type: "tool_reference"`

                            - `name: string`

                        - `BetaWebFetchURLSourceExcept object`

                          The tool filter variant under which every result but the named
                          tools' contributes.

                          - `type: "except"`

                          - `tools: array of BetaWebFetchURLSourceToolReference`

                            - `type: "tool_reference"`

                            - `name: string`

                      - `server_tool_results: optional BetaWebFetchURLSourceAll or BetaWebFetchURLSourceNone or BetaWebFetchURLSourceOnly or BetaWebFetchURLSourceExcept`

                        Which server tools' results contribute fetchable URLs: "all", "none", or an only or except list of server tool names from tools[]; only web_search and web_fetch results ever contribute.

                        - `BetaWebFetchURLSourceAll object`

                          The `url_sources` variant under which a source contributes in
                          full: every result of the tool filter's source, or all user input.

                        - `BetaWebFetchURLSourceNone object`

                          The `url_sources` variant under which a source contributes nothing:
                          no result of the tool filter's source, or no user input.

                        - `BetaWebFetchURLSourceOnly object`

                          The tool filter variant under which only the named tools' results
                          contribute.

                        - `BetaWebFetchURLSourceExcept object`

                          The tool filter variant under which every result but the named
                          tools' contributes.

                      - `user_input: optional BetaWebFetchURLSourceAll or BetaWebFetchURLSourceNone`

                        Whether URLs in user messages are fetchable: "all" or "none".

                        - `BetaWebFetchURLSourceAll object`

                          The `url_sources` variant under which a source contributes in
                          full: every result of the tool filter's source, or all user input.

                        - `BetaWebFetchURLSourceNone object`

                          The `url_sources` variant under which a source contributes nothing:
                          no result of the tool filter's source, or no user input.

                  - `BetaWebSearchTool20260209 object`

                    - `type: "web_search_20260209"`

                    - `name: "web_search"`

                      Name of the tool.

                      This is how the tool will be called by the model and in `tool_use` blocks.

                    - `allowed_callers: optional array of "direct" or "code_execution_20250825" or "code_execution_20260120" or "code_execution_20260521"`

                      - `"direct"`

                      - `"code_execution_20250825"`

                      - `"code_execution_20260120"`

                      - `"code_execution_20260521"`

                    - `allowed_domains: optional array of string or null`

                      If provided, only these domains will be included in results. Cannot be used alongside `blocked_domains`.

                    - `blocked_domains: optional array of string or null`

                      If provided, these domains will never appear in results. Cannot be used alongside `allowed_domains`.

                    - `cache_control: optional BetaCacheControlEphemeral or null`

                      Create a cache control breakpoint at this content block.

                    - `defer_loading: optional boolean`

                      If true, tool will not be included in initial system prompt. Only loaded when returned via tool_reference from tool search.

                    - `max_uses: optional number or null`

                      Maximum number of times the tool can be used in the API request.

                      minimum: 1

                    - `strict: optional boolean`

                      When true, guarantees schema validation on tool names and inputs

                    - `user_location: optional BetaUserLocation or null`

                      Parameters for the user's location. Used to provide more relevant search results.

                  - `BetaWebFetchTool20260209 object`

                    - `type: "web_fetch_20260209"`

                    - `name: "web_fetch"`

                      Name of the tool.

                      This is how the tool will be called by the model and in `tool_use` blocks.

                    - `allowed_callers: optional array of "direct" or "code_execution_20250825" or "code_execution_20260120" or "code_execution_20260521"`

                      - `"direct"`

                      - `"code_execution_20250825"`

                      - `"code_execution_20260120"`

                      - `"code_execution_20260521"`

                    - `allowed_domains: optional array of string or null`

                      List of domains to allow fetching from

                    - `blocked_domains: optional array of string or null`

                      List of domains to block fetching from

                    - `cache_control: optional BetaCacheControlEphemeral or null`

                      Create a cache control breakpoint at this content block.

                    - `citations: optional BetaCitationsConfigParam or null`

                      Citations configuration for fetched documents. Citations are disabled by default.

                    - `defer_loading: optional boolean`

                      If true, tool will not be included in initial system prompt. Only loaded when returned via tool_reference from tool search.

                    - `max_content_tokens: optional number or null`

                      Maximum number of tokens used by including web page text content in the context. The limit is approximate and does not apply to binary content such as PDFs.

                      minimum: 1

                    - `max_uses: optional number or null`

                      Maximum number of times the tool can be used in the API request.

                      minimum: 1

                    - `strict: optional boolean`

                      When true, guarantees schema validation on tool names and inputs

                    - `url_sources: optional BetaWebFetchURLSources or null`

                      Which sources contribute to the set of URLs the tool may fetch. Omitted means every source.

                  - `BetaWebFetchTool20260309 object`

                    Web fetch tool with use_cache parameter for bypassing cached content.

                    - `type: "web_fetch_20260309"`

                    - `name: "web_fetch"`

                      Name of the tool.

                      This is how the tool will be called by the model and in `tool_use` blocks.

                    - `allowed_callers: optional array of "direct" or "code_execution_20250825" or "code_execution_20260120" or "code_execution_20260521"`

                      - `"direct"`

                      - `"code_execution_20250825"`

                      - `"code_execution_20260120"`

                      - `"code_execution_20260521"`

                    - `allowed_domains: optional array of string or null`

                      List of domains to allow fetching from

                    - `blocked_domains: optional array of string or null`

                      List of domains to block fetching from

                    - `cache_control: optional BetaCacheControlEphemeral or null`

                      Create a cache control breakpoint at this content block.

                    - `citations: optional BetaCitationsConfigParam or null`

                      Citations configuration for fetched documents. Citations are disabled by default.

                    - `defer_loading: optional boolean`

                      If true, tool will not be included in initial system prompt. Only loaded when returned via tool_reference from tool search.

                    - `max_content_tokens: optional number or null`

                      Maximum number of tokens used by including web page text content in the context. The limit is approximate and does not apply to binary content such as PDFs.

                      minimum: 1

                    - `max_uses: optional number or null`

                      Maximum number of times the tool can be used in the API request.

                      minimum: 1

                    - `strict: optional boolean`

                      When true, guarantees schema validation on tool names and inputs

                    - `url_sources: optional BetaWebFetchURLSources or null`

                      Which sources contribute to the set of URLs the tool may fetch. Omitted means every source.

                    - `use_cache: optional boolean`

                      Whether to use cached content. Set to false to bypass the cache and fetch fresh content. Only set to false when the user explicitly requests fresh content or when fetching rapidly-changing sources.

                  - `BetaWebSearchTool20260318 object`

                    - `type: "web_search_20260318"`

                    - `name: "web_search"`

                      Name of the tool.

                      This is how the tool will be called by the model and in `tool_use` blocks.

                    - `allowed_callers: optional array of "direct" or "code_execution_20250825" or "code_execution_20260120" or "code_execution_20260521"`

                      - `"direct"`

                      - `"code_execution_20250825"`

                      - `"code_execution_20260120"`

                      - `"code_execution_20260521"`

                    - `allowed_domains: optional array of string or null`

                      If provided, only these domains will be included in results. Cannot be used alongside `blocked_domains`.

                    - `blocked_domains: optional array of string or null`

                      If provided, these domains will never appear in results. Cannot be used alongside `allowed_domains`.

                    - `cache_control: optional BetaCacheControlEphemeral or null`

                      Create a cache control breakpoint at this content block.

                    - `defer_loading: optional boolean`

                      If true, tool will not be included in initial system prompt. Only loaded when returned via tool_reference from tool search.

                    - `max_uses: optional number or null`

                      Maximum number of times the tool can be used in the API request.

                      minimum: 1

                    - `response_inclusion: optional "full" or "excluded"`

                      How this tool's result blocks appear in the API response when the result was consumed by a completed code_execution call in the same turn. 'full' returns the complete content (default). 'excluded' drops the nested server_tool_use and result block pair entirely. Results from direct calls, or from code_execution calls that paused before completing, are always returned in full so they can be sent back on the next turn.

                      - `"full"`

                      - `"excluded"`

                    - `strict: optional boolean`

                      When true, guarantees schema validation on tool names and inputs

                    - `user_location: optional BetaUserLocation or null`

                      Parameters for the user's location. Used to provide more relevant search results.

                  - `BetaWebFetchTool20260318 object`

                    - `type: "web_fetch_20260318"`

                    - `name: "web_fetch"`

                      Name of the tool.

                      This is how the tool will be called by the model and in `tool_use` blocks.

                    - `allowed_callers: optional array of "direct" or "code_execution_20250825" or "code_execution_20260120" or "code_execution_20260521"`

                      - `"direct"`

                      - `"code_execution_20250825"`

                      - `"code_execution_20260120"`

                      - `"code_execution_20260521"`

                    - `allowed_domains: optional array of string or null`

                      List of domains to allow fetching from

                    - `blocked_domains: optional array of string or null`

                      List of domains to block fetching from

                    - `cache_control: optional BetaCacheControlEphemeral or null`

                      Create a cache control breakpoint at this content block.

                    - `citations: optional BetaCitationsConfigParam or null`

                      Citations configuration for fetched documents. Citations are disabled by default.

                    - `defer_loading: optional boolean`

                      If true, tool will not be included in initial system prompt. Only loaded when returned via tool_reference from tool search.

                    - `max_content_tokens: optional number or null`

                      Maximum number of tokens used by including web page text content in the context. The limit is approximate and does not apply to binary content such as PDFs.

                      minimum: 1

                    - `max_uses: optional number or null`

                      Maximum number of times the tool can be used in the API request.

                      minimum: 1

                    - `response_inclusion: optional "full" or "excluded"`

                      How this tool's result blocks appear in the API response when the result was consumed by a completed code_execution call in the same turn. 'full' returns the complete content (default). 'excluded' drops the nested server_tool_use and result block pair entirely. Results from direct calls, or from code_execution calls that paused before completing, are always returned in full so they can be sent back on the next turn.

                      - `"full"`

                      - `"excluded"`

                    - `strict: optional boolean`

                      When true, guarantees schema validation on tool names and inputs

                    - `url_sources: optional BetaWebFetchURLSources or null`

                      Which sources contribute to the set of URLs the tool may fetch. Omitted means every source.

                    - `use_cache: optional boolean`

                      Whether to use cached content. Set to false to bypass the cache and fetch fresh content. Only set to false when the user explicitly requests fresh content or when fetching rapidly-changing sources.

                  - `BetaAdvisorTool20260301 object`

                    - `type: "advisor_20260301"`

                    - `model: Model`

                      The model that will complete your prompt.

                      See [models](https://docs.anthropic.com/en/docs/models-overview) for additional details and options.

                      - `"claude-opus-5-6"`

                        Powerful intelligence for coding, knowledge work, and long-running agents

                      - `"claude-sonnet-5-6"`

                        Efficient model for coding and agents

                      - `"claude-fable-5-2"`

                        Built for the most ambitious work in coding, enterprise workflows, and the sciences

                      - `"claude-mythos-5-2"`

                        Built for the most demanding cybersecurity and life sciences research, available through verification programs

                      - `"claude-haiku-5-5"`

                        Fastest model for high-volume, real-time tasks

                      - `"claude-sonnet-5-5"`

                        Efficient model for coding and agents

                      - `"claude-fable-5-1"`

                        Frontier intelligence for ambitious tasks across coding, scientific discovery, and enterprise workflows

                      - `"claude-opus-5-5"`

                        Powerful intelligence for coding, knowledge work, and long-running agents

                      - `"claude-mythos-5-1"`

                        Our most capable model for cybersecurity and biology research, available through trusted access programs

                      - `"claude-sonnet-5"`

                        Efficient model for coding and agents

                      - `"claude-fable-5"`

                        Next generation of intelligence for the hardest knowledge work and coding problems

                      - `"claude-mythos-5"`

                        Most capable model for cybersecurity and biology research

                      - `"claude-opus-5"`

                        Powerful intelligence for long-running agents and coding

                      - `"claude-opus-4-8"`

                        Powerful intelligence for long-running agents and coding

                      - `"claude-opus-4-7"`

                        Powerful intelligence for long-running agents and coding

                      - `"claude-opus-4-6"`

                        Powerful intelligence for long-running agents and coding

                      - `"claude-sonnet-4-6"`

                        Best combination of speed and intelligence

                      - `"claude-haiku-4-5"`

                      - `"claude-haiku-4-5-20251001"`

                      - `"claude-opus-4-5"`

                        **Deprecated**: Will reach end-of-life on January 22, 2027. Please migrate to claude-opus-5-5. Visit https://docs.anthropic.com/en/docs/resources/model-deprecations for more information.

                        Powerful intelligence for long-running agents and coding

                      - `"claude-opus-4-5-20251101"`

                        **Deprecated**: Will reach end-of-life on January 22, 2027. Please migrate to claude-opus-5-5. Visit https://docs.anthropic.com/en/docs/resources/model-deprecations for more information.

                        Powerful intelligence for long-running agents and coding

                      - `string`

                    - `name: "advisor"`

                      Name of the tool.

                      This is how the tool will be called by the model and in `tool_use` blocks.

                    - `allowed_callers: optional array of "direct" or "code_execution_20250825" or "code_execution_20260120" or "code_execution_20260521"`

                      - `"direct"`

                      - `"code_execution_20250825"`

                      - `"code_execution_20260120"`

                      - `"code_execution_20260521"`

                    - `cache_control: optional BetaCacheControlEphemeral or null`

                      Create a cache control breakpoint at this content block.

                    - `caching: optional BetaCacheControlEphemeral or null`

                      Caching for the advisor's own prompt. When set, each advisor call writes a cache entry at the given TTL so subsequent calls in the same conversation read the stable prefix. When omitted, the advisor prompt is not cached.

                    - `defer_loading: optional boolean`

                      If true, tool will not be included in initial system prompt. Only loaded when returned via tool_reference from tool search.

                    - `max_tokens: optional number or null`

                      Bounds the advisor's total output (thinking + text) per call. When the advisor hits this cap, the returned advisor_result or advisor_redacted_result block carries stop_reason='max_tokens', and a truncation note is appended to the advice text the worker model sees (inside the encrypted blob in redacted mode). When set, the API also passes the advisor its remaining-token budget, so the advisor shapes its output toward the cap. When omitted, the advisor model's default output cap applies and the API doesn't pass a budget.

                      minimum: 1024

                    - `max_uses: optional number or null`

                      Maximum number of times the tool can be used in the API request.

                      minimum: 1

                    - `strict: optional boolean`

                      When true, guarantees schema validation on tool names and inputs

                  - `BetaToolSearchToolBM25_20251119 object`

                    - `type: "tool_search_tool_bm25_20251119" or "tool_search_tool_bm25"`

                      - `"tool_search_tool_bm25_20251119"`

                      - `"tool_search_tool_bm25"`

                    - `name: "tool_search_tool_bm25"`

                      Name of the tool.

                      This is how the tool will be called by the model and in `tool_use` blocks.

                    - `allowed_callers: optional array of "direct" or "code_execution_20250825" or "code_execution_20260120" or "code_execution_20260521"`

                      - `"direct"`

                      - `"code_execution_20250825"`

                      - `"code_execution_20260120"`

                      - `"code_execution_20260521"`

                    - `cache_control: optional BetaCacheControlEphemeral or null`

                      Create a cache control breakpoint at this content block.

                    - `defer_loading: optional boolean`

                      If true, tool will not be included in initial system prompt. Only loaded when returned via tool_reference from tool search.

                    - `strict: optional boolean`

                      When true, guarantees schema validation on tool names and inputs

                  - `BetaToolSearchToolRegex20251119 object`

                    - `type: "tool_search_tool_regex_20251119" or "tool_search_tool_regex"`

                      - `"tool_search_tool_regex_20251119"`

                      - `"tool_search_tool_regex"`

                    - `name: "tool_search_tool_regex"`

                      Name of the tool.

                      This is how the tool will be called by the model and in `tool_use` blocks.

                    - `allowed_callers: optional array of "direct" or "code_execution_20250825" or "code_execution_20260120" or "code_execution_20260521"`

                      - `"direct"`

                      - `"code_execution_20250825"`

                      - `"code_execution_20260120"`

                      - `"code_execution_20260521"`

                    - `cache_control: optional BetaCacheControlEphemeral or null`

                      Create a cache control breakpoint at this content block.

                    - `defer_loading: optional boolean`

                      If true, tool will not be included in initial system prompt. Only loaded when returned via tool_reference from tool search.

                    - `strict: optional boolean`

                      When true, guarantees schema validation on tool names and inputs

                  - `BetaMCPToolset object`

                    Configuration for a group of tools from an MCP server.

                    Allows configuring enabled status and defer_loading for all tools
                    from an MCP server, with optional per-tool overrides.

                    - `type: "mcp_toolset"`

                    - `mcp_server_name: string`

                      Name of the MCP server to configure tools for

                      minLength: 1, maxLength: 255

                    - `cache_control: optional BetaCacheControlEphemeral or null`

                      Create a cache control breakpoint at this content block.

                    - `configs: optional map[BetaMCPToolConfig] or null`

                      Configuration overrides for specific tools, keyed by tool name

                      - `defer_loading: optional boolean`

                      - `enabled: optional boolean`

                    - `default_config: optional BetaMCPToolDefaultConfig`

                      Default configuration applied to all tools from this server

                      - `defer_loading: optional boolean`

                      - `enabled: optional boolean`

                    - `tools: optional array of BetaMCPToolParam or null`

                      The server's tool listing, pinned: when present, the server is not asked for its tools before sampling and exactly these entries, with `default_config` and `configs` applied, are the toolset's tools. Copy it from the `mcp_tool_listing` block of an earlier response.

                      - `input_schema: map[unknown]`

                        The tool's input schema as the MCP server lists it, verbatim.

                      - `name: string`

                        The tool's name as the MCP server lists it (not prefixed with the server name).

                        minLength: 1

                      - `description: optional string or null`

                        The tool's description as the MCP server lists it.

                  - `BetaWaitTool20261101 object`

                    The tool that the model calls when it has nothing to do until a running
                    tool call has a result.

                    Declare it from the first request of a conversation, so that `tools` does not
                    change midway. A request must declare it once `messages` holds a `tool_result`
                    whose `status` is `running`, or a later result for the same call.

                    The API does not wait. After a `wait` call, send your next request when a
                    result is ready, or when any `timeout_seconds` in the `wait` call's input or
                    your `max_wait_seconds` has passed. In that request, answer the `wait` call
                    with a `tool_result` of its own, and send each ready result as a `tool_result`
                    with the `tool_use_id` of the call that it belongs to.

                    - `type: "wait_20261101"`

                    - `name: "wait"`

                      Name of the tool.

                      This is how the tool will be called by the model and in `tool_use` blocks.

                    - `cache_control: optional BetaCacheControlEphemeral or null`

                      Create a cache control breakpoint at this content block.

                    - `max_wait_seconds: optional number`

                      The longest that one wait may last, in seconds. The model is told this limit. The API does not enforce it, so your code must end the wait.

                      minimum: 1, maximum: 86400

          - `BetaResponseToolRemovalBlock object`

            An entry of a `compaction` block's `tool_changes`: a tool of the
            request's `tools` (or an MCP tool or toolset) that the compacted range
            withdrew. Send it back unchanged.

            - `type: "tool_removal"`

              default: tool_removal

            - `tool: BetaResponseToolChangeToolReference or BetaResponseToolChangeMCPToolReference or BetaResponseToolChangeMCPToolsetReference`

              A reference to the withdrawn `tools` entry, MCP tool or MCP toolset.

              - `BetaResponseToolChangeToolReference object`

                Reference to a single tool, by the name the model uses to call it, as
                a `compaction` block's `tool_changes` entry reports it: a tool
                declared in `tools` or defined by an earlier `tool_addition` block.
                Send it back unchanged with the block.

              - `BetaResponseToolChangeMCPToolReference object`

                Reference to a single MCP tool, by its server and its name on that
                server, as a `compaction` block's `tool_changes` entry reports it.
                Send it back unchanged with the block.

              - `BetaResponseToolChangeMCPToolsetReference object`

                Reference to every tool in the named MCP server's toolset, as a
                `compaction` block's `tool_changes` entry reports it. Send it back
                unchanged with the block.

      - `BetaFallbackBlock object`

        Marks the point in `content` where one model's output gives way to the next.

        One block appears per hop where a preceding model actually ran this turn and
        declined. A turn where no preceding model ran and declined has no such
        boundary and carries no block — the signal for whether a fallback model
        served the response is the presence of a `fallback_message` entry in
        `usage.iterations`, not this block.

        The block is treated like a server-tool content block for streaming: it
        arrives via the standard `content_block_start` / `content_block_stop`
        pair and carries no deltas.

        - `type: "fallback"`

          default: fallback

        - `from: BetaFallbackInfo`

          The model whose output ends at this point — the model that declined at this hop. When the declining hop is the requested model, its `model` echoes the top-level `model` string the caller sent (alias or canonical); when the declining hop is a fallback model, its `model` is that model's canonical id.

          - `model: Model`

            The model that will complete your prompt.

            See [models](https://docs.anthropic.com/en/docs/models-overview) for additional details and options.

        - `to: BetaFallbackInfo`

          The fallback model producing the content that follows this block. Its `model` is always the canonical id.

        - `trigger: BetaFallbackRefusalTrigger`

          What caused the `from` model to hand over at this hop.

          - `type: "refusal"`

            default: refusal

          - `category: "cyber" or "bio" or "frontier_llm" or 3 more or null`

            The policy category that triggered the `from` model's refusal at this hop. `null` when the refusal doesn't map to a named category. Same vocabulary as `stop_details.category`.

            - `"cyber"`

              The request could enable cyber harm, such as malware or exploit development. Benign cybersecurity work can also trigger this category.

            - `"bio"`

              The request could enable biological harm, such as dangerous lab methods. Beneficial life sciences work can also trigger this category.

            - `"frontier_llm"`

              The request may involve work that could speed up frontier AI development. Adjacent AI research work can also trigger this category.

            - `"reasoning_extraction"`

              The request asks the model to reproduce its internal reasoning in the response text. To get reasoning in a structured form instead, use [adaptive thinking](https://platform.claude.com/docs/en/build-with-claude/adaptive-thinking?sdk=http).

            - `"general_harms"`

              The request could be related to an area that was determined as harmful. Benign work might sometimes trigger this category.

            - `"cryptanalysis"`

              The request could help with research aimed at breaking widely used cryptography deployed in real-world systems, including legacy or deprecated schemes, or at solving the math problems that this cryptography relies on. Benign math and cybersecurity work can also trigger this category.

      - `BetaMCPToolListingBlock object`

        The tool listing the server fetched from an MCP server while producing
        this response. Send the assistant message back unchanged, this block
        included, so later requests use this listing instead of asking the MCP
        server again.

        - `type: "mcp_tool_listing"`

          default: mcp_tool_listing

        - `mcp_server_name: string`

        - `tools: array of BetaMCPTool`

          - `input_schema: map[unknown]`

          - `name: string`

          - `description: optional string`

    - `context_management: BetaContextManagementResponse or null`

      Context management response.

      Information about context management strategies applied during the request.

      - `applied_edits: array of BetaClearToolUses20250919EditResponse or BetaClearThinking20251015EditResponse`

        List of context management edits that were applied.

        - `BetaClearToolUses20250919EditResponse object`

          - `type: "clear_tool_uses_20250919"`

            The type of context management edit applied.

            default: clear_tool_uses_20250919

          - `cleared_input_tokens: number`

            Number of input tokens cleared by this edit.

            minimum: 0

          - `cleared_tool_uses: number`

            Number of tool uses that were cleared.

            minimum: 0

        - `BetaClearThinking20251015EditResponse object`

          - `type: "clear_thinking_20251015"`

            The type of context management edit applied.

            default: clear_thinking_20251015

          - `cleared_input_tokens: number`

            Number of input tokens cleared by this edit.

            minimum: 0

          - `cleared_thinking_turns: number`

            Number of thinking turns that were cleared.

            minimum: 0

    - `diagnostics: BetaDiagnostics or null`

      Request-level diagnostics. `null` when the request did not supply `diagnostics`, or when it did and no prompt-cache divergence was detected.

      - `cache_miss_reason: BetaCacheMissReason or null`

        Explains why the prompt cache could not fully reuse the prefix from the request identified by `diagnostics.previous_message_id`. `null` means diagnosis is still pending — the response was serialized before the background comparison completed.

        - `BetaCacheMissModelChanged object`

          A `cache_miss_reason` for a request whose `model` or `speed` differs from the previous request's.

          See the [cache diagnostics guide](https://platform.claude.com/docs/en/build-with-claude/cache-diagnostics?sdk=http#cache-miss-reason-types) to learn what to change for each reason.

          - `type: "model_changed"`

            default: model_changed

          - `cache_missed_input_tokens: number`

            Approximate number of input tokens that would have been read from cache had the prefix matched the previous request.

        - `BetaCacheMissSystemChanged object`

          A `cache_miss_reason` for a request whose `system` differs from the previous request's.

          See the [cache diagnostics guide](https://platform.claude.com/docs/en/build-with-claude/cache-diagnostics?sdk=http#cache-miss-reason-types) to learn what to change for each reason.

          - `type: "system_changed"`

            default: system_changed

          - `cache_missed_input_tokens: number`

            Approximate number of input tokens that would have been read from cache had the prefix matched the previous request.

        - `BetaCacheMissToolsChanged object`

          A `cache_miss_reason` for a request whose `tools` differ from the previous request's, for example because tools were added, removed, or reordered.

          See the [cache diagnostics guide](https://platform.claude.com/docs/en/build-with-claude/cache-diagnostics?sdk=http#cache-miss-reason-types) to learn what to change for each reason.

          - `type: "tools_changed"`

            default: tools_changed

          - `cache_missed_input_tokens: number`

            Approximate number of input tokens that would have been read from cache had the prefix matched the previous request.

        - `BetaCacheMissMessagesChanged object`

          A `cache_miss_reason` for a request whose `messages` differ from the previous request's in an earlier entry, instead of only having entries appended. The `model`, `system`, and `tools` match.

          See the [cache diagnostics guide](https://platform.claude.com/docs/en/build-with-claude/cache-diagnostics?sdk=http#cache-miss-reason-types) to learn what to change for each reason.

          - `type: "messages_changed"`

            default: messages_changed

          - `cache_missed_input_tokens: number`

            Approximate number of input tokens that would have been read from cache had the prefix matched the previous request.

        - `BetaCacheMissPreviousMessageNotFound object`

          A `cache_miss_reason` for when the API doesn't have a stored record of the request that `diagnostics.previous_message_id` references.

          This doesn't mean that this request changed.

          See the [cache diagnostics guide](https://platform.claude.com/docs/en/build-with-claude/cache-diagnostics?sdk=http#cache-miss-reason-types) to learn what to change for each reason.

          - `type: "previous_message_not_found"`

            default: previous_message_not_found

        - `BetaCacheMissUnavailable object`

          A `cache_miss_reason` for when the API can't give a diagnosis. The request itself was processed normally.

          This includes a request whose `model`, `system`, and `tools` match the previous request's but whose other prompt-affecting parameters, such as `thinking` or `tool_choice`, differ.

          See the [cache diagnostics guide](https://platform.claude.com/docs/en/build-with-claude/cache-diagnostics?sdk=http#cache-miss-reason-types) to learn what to change for each reason.

          - `type: "unavailable"`

            default: unavailable

    - `model: Model`

      The model that will complete your prompt.

      See [models](https://docs.anthropic.com/en/docs/models-overview) for additional details and options.

    - `role: "assistant"`

      Conversational role of the generated message.

      This will always be `"assistant"`.

      default: assistant

    - `stop_details: BetaStopDetails or null`

      Structured information about why model output stopped.

      This is `null` when the `stop_reason` has no additional detail to report.

      - `BetaRefusalStopDetails object`

        Structured information about a refusal.

        - `type: "refusal"`

          default: refusal

        - `category: "cyber" or "bio" or "frontier_llm" or 3 more or null`

          The policy category that triggered the refusal.

          `null` when the refusal doesn't map to a named category.

          - `"cyber"`

            The request could enable cyber harm, such as malware or exploit development. Benign cybersecurity work can also trigger this category.

          - `"bio"`

            The request could enable biological harm, such as dangerous lab methods. Beneficial life sciences work can also trigger this category.

          - `"frontier_llm"`

            The request may involve work that could speed up frontier AI development. Adjacent AI research work can also trigger this category.

          - `"reasoning_extraction"`

            The request asks the model to reproduce its internal reasoning in the response text. To get reasoning in a structured form instead, use [adaptive thinking](https://platform.claude.com/docs/en/build-with-claude/adaptive-thinking?sdk=http).

          - `"general_harms"`

            The request could be related to an area that was determined as harmful. Benign work might sometimes trigger this category.

          - `"cryptanalysis"`

            The request could help with research aimed at breaking widely used cryptography deployed in real-world systems, including legacy or deprecated schemes, or at solving the math problems that this cryptography relies on. Benign math and cybersecurity work can also trigger this category.

        - `explanation: string or null`

          Human-readable explanation of the refusal.

          This text is not guaranteed to be stable. `null` when no explanation is available for the category.

        - `fallback_credit_token: string or null`

          Opaque code that refunds the cache-miss cost when retrying this refused
          request on the fallback model. Pass it as `fallback_credit_token` on the
          retry request. Expires 5 minutes after the refusal.

          The retry is sent either with the same request body (`system`, `messages`,
          `tools`, and other render-shaping fields), or with the same body plus one
          appended `assistant` message whose content is the partial text (with any
          trailing whitespace stripped from the final text block) and paired
          server-tool blocks from this refusal — which also authorizes that
          appended turn as an assistant-prefill continuation on models that otherwise
          disallow prefill. A token minted mid-server-tool-loop whose partial content
          was continuable may only be redeemed the second way — if a same-body retry
          is rejected with a 400 saying the token must be redeemed by continuing the
          partial response, retry the second way instead. Either way: same workspace,
          same platform; a mismatch is a 400. Resending a token for an already-warm
          prefix is permitted but yields no additional credit.

          `null` when the refused model isn't eligible for a fallback credit.

        - `fallback_has_prefill_claim: boolean or null`

          Whether the accompanying `fallback_credit_token` may be redeemed with the
          appended-assistant retry form. Only set when `fallback_credit_token` is
          present.

          `true`: retry by resending the same request body plus one appended
          `assistant` message whose content is this response's `content` with any
          trailing whitespace stripped from the final text block and unpaired
          `tool_use` blocks omitted (the same appended-turn shape described on
          `fallback_credit_token`), with the token attached. `false`: retry by
          resending the original request body unchanged, with the token attached —
          the appended-assistant form is not available for this refusal (no
          continuable partial content, or the request uses `output_format` or a
          `tool_choice` that forces tool use). One exception: when the request used
          `output_format` or a forced `tool_choice` and the refusal arrived after
          server tools (including MCP connector tools) had already executed, the
          token may not be redeemable by either retry form; if the exact-body retry
          is then rejected with a 400 saying the token must be redeemed by
          continuing the partial response, discard the token and retry without it.

          Advisory: if an appended-assistant retry is rejected with a 400 despite
          `true`, fall back to resending the original request body with the token.

        - `recommended_model: string or null`

          The server's suggested retry target for this refusal. Populated when a fallback attempt could not be made (the fallback model's rate limit was exhausted, or it was overloaded); names the fallback model the caller can retry directly. Null otherwise.

        - `resumption: BetaRefusalStopDetailsResumption or null`

          Whether another model can take over the turn with a token. `null` when the request does not enable `resumption`. When it is set, `fallback_credit_token` and `fallback_has_prefill_claim` are `null`.

          - `BetaResumptionAvailableOnOtherModel object`

            This refusal has a token for another model.

            - `type: "available_on_other_model"`

              default: available_on_other_model

            - `token: string`

              Opaque token that lets another model take over the turn. Send the request again with `model` set to a permitted fallback target of the model that refused, without `fallbacks`, and with `resumption` set to `{"type": "enabled", "token": "..."}`, using this value as the token. To continue the turn, end `messages` in all of the complete blocks of the turn. To start again, send none of them. The token expires 5 minutes after the refusal.

          - `BetaResumptionUnavailable object`

            This stop has no token.

            - `type: "unavailable"`

              default: unavailable

      - `BetaPauseStopDetails object`

        The server paused the turn. The caller continues it by sending the request again with the response's content at the end of `messages` in an `assistant` message. That request also sends the token, or disables `resumption`.

        - `type: "pause_turn"`

          default: pause_turn

        - `resumption: BetaStopDetailsResumption`

          Whether this stop has a token.

          - `BetaResumptionAvailable object`

            This stop has a token.

            - `type: "available"`

              default: available

            - `token: string`

              Opaque token that continues the turn. Send the request again with the response's content at the end of `messages` in an `assistant` message, and `resumption` set to `{"type": "enabled", "token": "..."}`, using this value as the token.

              Store the token and send it back unchanged, within 24 hours. It can be far larger than the rest of the response, and its size and encoding can change.

          - `BetaResumptionUnavailable object`

            This stop has no token.

      - `BetaMaxTokensStopDetails object`

        The response reached `max_tokens`.

        - `type: "max_tokens"`

          default: max_tokens

        - `resumption: BetaStopDetailsResumption`

          Whether this stop has a token.

      - `BetaServerTimeoutStopDetails object`

        The response reached the server timeout.

        - `type: "server_timeout"`

          default: server_timeout

        - `resumption: BetaStopDetailsResumption`

          Whether this stop has a token.

      - `BetaEndTurnStopDetails object`

        The model reached a natural stopping point.

        - `type: "end_turn"`

          default: end_turn

      - `BetaToolUseStopDetails object`

        The model called one or more tools.

        - `type: "tool_use"`

          default: tool_use

      - `BetaStopSequenceStopDetails object`

        The model wrote a stop sequence.

        - `type: "stop_sequence"`

          default: stop_sequence

      - `BetaCompactionStopDetails object`

        The server compacted the conversation.

        - `type: "compaction"`

          default: compaction

      - `BetaModelContextWindowExceededStopDetails object`

        The turn filled the model's context window.

        - `type: "model_context_window_exceeded"`

          default: model_context_window_exceeded

      - `BetaSchemaEnforcementFailedStopDetails object`

        The model's output didn't match your schema.

        - `type: "schema_enforcement_failed"`

          default: schema_enforcement_failed

    - `stop_reason: BetaStopReason or null`

      The reason the response stopped.

      Possible values:

      * `"end_turn"`: The model reached a natural stopping point.
      * `"max_tokens"`: The response reached your `max_tokens` limit or the model's maximum.
      * `"stop_sequence"`: The model generated one of your `stop_sequences`.
      * `"tool_use"`: The model called one or more tools.
      * `"pause_turn"`: The API paused a long-running turn. To continue, send the response back as-is in another request.
      * `"refusal"`: Streaming classifiers intervened to handle a possible policy violation.
      * `"model_context_window_exceeded"`: The model reached its context window limit.
      * `"schema_enforcement_failed"`: The model's output didn't match the schema of your output format or strict tool. Discard the response, and don't run its tool calls.

      This value is null only in the `message_start` event of a streaming response.

      - `"end_turn"`

      - `"max_tokens"`

      - `"stop_sequence"`

      - `"tool_use"`

      - `"pause_turn"`

      - `"server_timeout"`

      - `"compaction"`

      - `"refusal"`

      - `"model_context_window_exceeded"`

      - `"schema_enforcement_failed"`

    - `stop_sequence: string or null`

      Which custom stop sequence was generated, if any.

      This value will be a non-null string if one of your custom stop sequences was generated.

    - `usage: BetaUsage`

      Billing and rate-limit usage.

      Anthropic's API bills and rate-limits by token counts, as tokens represent the underlying cost to our systems.

      Under the hood, the API transforms requests into a format suitable for the model. The model's output then goes through a parsing stage before becoming an API response. As a result, the token counts in `usage` will not match one-to-one with the exact visible content of an API request or response.

      For example, `output_tokens` will be non-zero, even for an empty string response from Claude.

      Total input tokens in a request is the summation of `input_tokens`, `cache_creation_input_tokens`, and `cache_read_input_tokens`.

      - `cache_creation: BetaCacheCreation or null`

        Breakdown of cached tokens by TTL

        - `ephemeral_1h_input_tokens: number`

          The number of input tokens used to create the 1 hour cache entry.

          default: 0, minimum: 0

        - `ephemeral_5m_input_tokens: number`

          The number of input tokens used to create the 5 minute cache entry.

          default: 0, minimum: 0

      - `cache_creation_input_tokens: number or null`

        The number of input tokens used to create the cache entry.

        minimum: 0

      - `cache_read_input_tokens: number or null`

        The number of input tokens read from the cache.

        minimum: 0

      - `fallback_credit: BetaFallbackCreditUsage or null`

        Outcome of the `fallback_credit_token` presented on this request.

        Present on every response to a non-batch request that carried a
        `fallback_credit_token`, in either redemption mode; absent otherwise (batch
        items accept and ignore the token and carry no outcome object).

        - `status: BetaFallbackCreditRedeemed or BetaFallbackCreditNotApplied`

          Whether the fallback-credit reprice was applied to this response's billing.

          A union discriminated on `type`. `redeemed`: the retry is billed as if
          the conversation had been on the retry model all along — including when the
          resulting shift is zero because there was nothing to move. `not_applied`:
          no reprice was applied; the arm's `reason` says why.

          - `BetaFallbackCreditRedeemed object`

            The reprice was applied: the retry is billed as if the conversation
            had been on the retry model all along.

            - `type: "redeemed"`

              default: redeemed

          - `BetaFallbackCreditNotApplied object`

            No reprice was applied; `reason` says why.

            - `type: "not_applied"`

              default: not_applied

            - `reason: "body_mismatch" or "continuation_excluded" or "continuation_only" or 9 more`

              Why the reprice was not applied.

              A closed enum; additions to the redemption-check vocabulary arrive as
              deliberate schema updates.

              - `"body_mismatch"`

              - `"continuation_excluded"`

              - `"continuation_only"`

              - `"expired"`

              - `"invalid_target_model"`

              - `"not_enabled"`

              - `"reprice_unavailable"`

              - `"temporarily_unavailable"`

              - `"variant_fields_present"`

              - `"wrong_organization"`

              - `"wrong_platform"`

              - `"wrong_workspace"`

            - `remove_to_redeem: optional array of string or null`

              Request fields to remove before retrying, so the retry can redeem this
              token.

              Present exactly when `reason` is `variant_fields_present` — never null,
              never an empty array; absent otherwise. Fields are named only from your own request, and only after
              the sealed variant hash matched. A served best-effort retry has already
              been billed at normal price; nothing redeems retroactively, but a corrected
              re-send inside the token's five-minute window can still redeem.

      - `inference_geo: string or null`

        The geographic region where inference was performed for this request.

      - `input_tokens: number`

        The number of input tokens which were used.

        minimum: 0

      - `iterations: BetaIterationsUsage or null`

        Per-iteration token usage breakdown.

        Each entry represents one sampling iteration, with its own input/output token counts and cache statistics, discriminated by `type`. For `message` entries (model sampling iterations, such as the turns of a server-side tool use loop), this allows you to:

        - Calculate the context window size from the last `message` entry
        - Understand token accumulation across server-side tool use loops

        A `compaction` entry reports the token usage of the compaction operation itself — the server-side request that summarizes the context being closed — NOT the size of the context that was compacted away, and its token counts can be much smaller than that closed context (for example, a compaction that closes a ~200k-token context can report only a few thousand tokens). Do not derive the context window size from a `compaction` entry, even when it is the last entry. A `compaction` entry's tokens are not included in the top-level `usage` fields. When an input-token trigger is in effect (the default — 150,000 tokens unless configured otherwise), each `compaction` entry closes a context that had reached at least that threshold, though the context can exceed it by the final iteration's output and tool results.

        - `BetaMessageIterationUsage object`

          Token usage for a sampling iteration.

          - `type: "message"`

            Usage for a sampling iteration

            default: message

          - `cache_creation: BetaCacheCreation or null`

            Breakdown of cached tokens by TTL

          - `cache_creation_input_tokens: number`

            The number of input tokens used to create the cache entry.

            default: 0, minimum: 0

          - `cache_read_input_tokens: number`

            The number of input tokens read from the cache.

            default: 0, minimum: 0

          - `input_tokens: number`

            The number of input tokens which were used.

            minimum: 0

          - `model: Model or null`

            The model that will complete your prompt.

            See [models](https://docs.anthropic.com/en/docs/models-overview) for additional details and options.

          - `output_tokens: number`

            The number of output tokens which were used.

            minimum: 0

        - `BetaCompactionIterationUsage object`

          Token usage for a compaction iteration.

          - `type: "compaction"`

            Usage for a compaction iteration

            default: compaction

          - `cache_creation: BetaCacheCreation or null`

            Breakdown of cached tokens by TTL

          - `cache_creation_input_tokens: number`

            The number of input tokens used to create the cache entry.

            default: 0, minimum: 0

          - `cache_read_input_tokens: number`

            The number of input tokens read from the cache.

            default: 0, minimum: 0

          - `input_tokens: number`

            The number of input tokens which were used.

            minimum: 0

          - `output_tokens: number`

            The number of output tokens which were used.

            minimum: 0

        - `BetaAdvisorMessageIterationUsage object`

          Token usage for an advisor sub-inference iteration.

          - `type: "advisor_message"`

            Usage for an advisor sub-inference iteration

            default: advisor_message

          - `cache_creation: BetaCacheCreation or null`

            Breakdown of cached tokens by TTL

          - `cache_creation_input_tokens: number`

            The number of input tokens used to create the cache entry.

            default: 0, minimum: 0

          - `cache_read_input_tokens: number`

            The number of input tokens read from the cache.

            default: 0, minimum: 0

          - `input_tokens: number`

            The number of input tokens which were used.

            minimum: 0

          - `model: Model`

            The model that will complete your prompt.

            See [models](https://docs.anthropic.com/en/docs/models-overview) for additional details and options.

          - `output_tokens: number`

            The number of output tokens which were used.

            minimum: 0

        - `BetaFallbackMessageIterationUsage object`

          Token usage for the fallback-model attempt of a server-side fallback request.

          The terminal entry of a fallback-served turn: when a fallback hop's
          output is the returned message, the entry for the iteration that
          completed it carries this type in place of `message`. A declined hop
          and the serving hop's earlier tool-loop iterations produce `message`
          entries. Whether a fallback model served the response is signalled by
          the presence of this entry in `usage.iterations`.

          - `type: "fallback_message"`

            Usage for the fallback-model attempt that served the response

            default: fallback_message

          - `cache_creation: BetaCacheCreation or null`

            Breakdown of cached tokens by TTL

          - `cache_creation_input_tokens: number`

            The number of input tokens used to create the cache entry.

            default: 0, minimum: 0

          - `cache_read_input_tokens: number`

            The number of input tokens read from the cache.

            default: 0, minimum: 0

          - `input_tokens: number`

            The number of input tokens which were used.

            minimum: 0

          - `model: Model`

            The model that will complete your prompt.

            See [models](https://docs.anthropic.com/en/docs/models-overview) for additional details and options.

          - `output_tokens: number`

            The number of output tokens which were used.

            minimum: 0

      - `output_tokens: number`

        The number of output tokens which were used.

        minimum: 0

      - `output_tokens_details: BetaOutputTokensDetails or null`

        Breakdown of output tokens by category.

        `output_tokens` remains the inclusive, authoritative total used for billing.
        This object provides a read-only decomposition for observability — for example,
        how many of the billed output tokens were spent on internal reasoning that may
        have been summarized before being returned to you.

        - `thinking_tokens: number`

          Number of output tokens the model generated as internal reasoning, including
          the thinking-block delimiter tokens.

          Reflects the raw reasoning the model produced, not the (possibly shorter)
          summarized thinking text returned in the response body. It may differ from the model's exact
          generation count by a small number of tokens. Always ≤ `output_tokens`;
          `output_tokens - thinking_tokens` approximates the non-reasoning output.

          default: 0, minimum: 0

      - `server_tool_use: BetaServerToolUsage or null`

        The number of server tool requests.

        - `web_fetch_requests: number`

          The number of web fetch tool requests.

          default: 0, minimum: 0

        - `web_search_requests: number`

          The number of web search tool requests.

          default: 0, minimum: 0

      - `service_tier: "standard" or "priority" or "batch" or null`

        If the request used the priority, standard, or batch tier.

        - `"standard"`

        - `"priority"`

        - `"batch"`

      - `speed: "standard" or "fast" or null`

        The inference speed mode used for this request.

        - `"standard"`

        - `"fast"`

    - `incomplete_content: optional array of BetaIncompleteContentBlock`

      The block that was left out of `content` because the response stopped before the block finished. `[]` when no block was left out or the block is not shown, and in `message_start`: a streaming client builds the list from the block that closes with `incomplete: true`. Do not send an item back in a request.

      - `BetaIncompleteTextBlock object`

        - `type: "incomplete_text"`

          default: incomplete_text

        - `citations: array of BetaTextCitation or null`

          - `BetaCitationCharLocation object`

          - `BetaCitationPageLocation object`

          - `BetaCitationContentBlockLocation object`

          - `BetaCitationsWebSearchResultLocation object`

          - `BetaCitationSearchResultLocation object`

        - `text: string`

      - `BetaIncompleteThinkingBlock object`

        - `type: "incomplete_thinking"`

          default: incomplete_thinking

        - `thinking: string`

      - `BetaIncompleteToolUseBlock object`

        - `type: "incomplete_tool_use"`

          default: incomplete_tool_use

        - `name: string`

        - `partial_json: string`

          The input so far. It can be empty, and it can be invalid JSON.

        - `tool_use_id: string`

        - `toolset_name: string or null`

        - `caller: optional BetaToolUseCaller`

          Which party invoked the tool call: the model directly, or a server tool on its behalf.

          - `BetaDirectCaller object`

            Tool invocation directly from the model.

          - `BetaServerToolCaller object`

            Tool invocation generated by a server-side tool.

          - `BetaServerToolCaller20260120 object`

      - `BetaIncompleteServerToolUseBlock object`

        - `type: "incomplete_server_tool_use"`

          default: incomplete_server_tool_use

        - `name: string`

        - `partial_json: string`

          The input so far. It can be empty, and it can be invalid JSON.

        - `tool_use_id: string`

        - `caller: optional BetaToolUseCaller`

          Which party invoked the tool call: the model directly, or a server tool on its behalf.

      - `BetaIncompleteMCPToolUseBlock object`

        - `type: "incomplete_mcp_tool_use"`

          default: incomplete_mcp_tool_use

        - `name: string`

        - `partial_json: string`

          The input so far. It can be empty, and it can be invalid JSON.

        - `server_name: string`

        - `tool_use_id: string`

    - `input_transformations: optional array of BetaInputTransformation or null`

      Changes the API made to the request's input before showing it to the model,
      and blocks that failed a binding check but were left unchanged: one entry per
      block, in request order. Two entry types today. `thinking_dropped` — a
      `thinking`, `redacted_thinking` or `connector_text` block from the request's
      `messages` that was removed from the prompt instead of being shown to the
      model because it failed a binding check. `thinking_mismatch_allowed` — a
      `thinking` or `redacted_thinking` block that failed the conversation check
      (the conversation before it differs from the one it was created in, or it
      carries no record of one on a model that requires it) and was shown to the
      model all the same, because that check is not enforced for this request.
      More entry types may be added over time; ignore types you do not recognize.

      Requires `anthropic-beta: thinking-binding-controls-2026-08-01`. With this
      header, models that support extended thinking always return this array, even
      if it's empty (`[]`). Without the header, the API can still remove blocks but
      won't report them. Removed blocks don't count toward `usage.input_tokens`;
      blocks left in place do. When streaming, the array arrives in `message_start`.
      If a `message_delta` event sends the array again, use the last copy. After a
      mid-stream server-side model fallback, that copy lists the entries for the
      model that served the response.

      - `BetaThinkingDroppedInputTransformation object`

        - `type: "thinking_dropped"`

          Always `thinking_dropped` for this entry type.

          default: thinking_dropped

        - `path: string`

          Where the removed block was in your request, as `messages.{i}.content.{j}`:
          `i` indexes the `messages` array you sent and `j` that message's `content`
          array — the same form error messages use.

        - `reason: "model_binding_mismatch" or "prefix_binding_mismatch" or "organization_binding_mismatch" or "end_user_binding_mismatch"`

          Which binding check removed the block: `model_binding_mismatch` — it was
          created by a model whose reasoning the requested model may not read;
          `prefix_binding_mismatch` — the conversation before it differs from the
          conversation it was created in (the rest of that turn's consecutive thinking
          blocks are removed with it, each with this reason);
          `organization_binding_mismatch` — it was created under a different
          organization (an Anthropic organization, AWS account or Google Cloud project)
          and this organization is not one of its additional organizations;
          `end_user_binding_mismatch` — it was created for a different end user, or
          was removed by the consumer-organization binding. A block that would fail
          several checks reports one reason, in this order of precedence:
          `organization_binding_mismatch`, `end_user_binding_mismatch`,
          `model_binding_mismatch`, `prefix_binding_mismatch`.

          - `"model_binding_mismatch"`

          - `"prefix_binding_mismatch"`

          - `"organization_binding_mismatch"`

          - `"end_user_binding_mismatch"`

      - `BetaThinkingMismatchAllowedInputTransformation object`

        - `type: "thinking_mismatch_allowed"`

          Always `thinking_mismatch_allowed` for this entry type.

          default: thinking_mismatch_allowed

        - `path: string`

          Where the block is in your request, as `messages.{i}.content.{j}`:
          `i` indexes the `messages` array you sent and `j` that message's `content`
          array — the same form error messages use.

        - `reason: "model_binding_mismatch" or "prefix_binding_mismatch" or "organization_binding_mismatch" or "end_user_binding_mismatch"`

          Which binding check the block failed; the block was shown to the model all
          the same. Always `prefix_binding_mismatch` today — the conversation before
          the block differs from the conversation it was created in, or the block
          carries no record of one on a model that requires it. Were the check
          enforced for this request, the block would have been removed or the request
          rejected (`thinking.block_binding.prefix_mismatch_behavior`). A removal also
          takes the rest of that turn's consecutive thinking blocks, whereas here each
          block is checked on its own, so `thinking_mismatch_allowed` entries are a
          lower bound on what enforcement would remove.

          - `"model_binding_mismatch"`

          - `"prefix_binding_mismatch"`

          - `"organization_binding_mismatch"`

          - `"end_user_binding_mismatch"`