---
title: Bedrock
url: https://platform.claude.com/docs/en/api/beta/bedrock
---

# Bedrock

## Bedrock › Agents

To set up the client, see [Claude Managed Agents for Amazon Bedrock](https://platform.claude.com/docs/en/managed-agents/amazon-bedrock?sdk=http).

### Create Agent

**POST** `/anthropic/v1/agents`

Create Agent

#### Headers

- `"anthropic-version": optional string`

  The version of the Claude API you want to use.

  Read more about versioning and our version history [here](https://platform.claude.com/docs/en/api/versioning?sdk=http).

- `"anthropic-beta": optional array of AnthropicBeta`

  This endpoint is in beta: requests must send `managed-agents-2026-04-01` in this header.

  - `string`

  - `"computer-use-2024-10-22"`

  - `"computer-use-2025-01-24"`

  - `"output-128k-2025-02-19"`

  - `"mcp-client-2025-04-04"`

  - `"mcp-client-2025-11-20"`

  - `"dev-full-thinking-2025-05-14"`

  - `"interleaved-thinking-2025-05-14"`

  - `"code-execution-2025-05-22"`

  - `"context-1m-2025-08-07"`

  - `"context-management-2025-06-27"`

  - `"model-context-window-exceeded-2025-08-26"`

  - `"fast-mode-2026-02-01"`

  - `"output-300k-2026-03-24"`

  - `"user-profiles-2026-03-24"`

  - `"user-profiles-2026-08-18"`

  - `"user-profiles-2026-09-04"`

  - `"advisor-tool-2026-03-01"`

  - `"managed-agents-2026-04-01"`

  - `"dreaming-2026-04-21"`

  - `"thinking-token-count-2026-05-13"`

  - `"server-side-fallback-2026-06-01"`

  - `"server-side-fallback-2026-07-01"`

  - `"fallback-credit-2026-06-01"`

  - `"fallback-credit-2026-07-01"`

  - `"agent-memory-2026-07-22"`

  - `"mid-conversation-tool-changes-2026-07-01"`

  - `"compact-2026-01-12"`

  - `"computer-use-2025-11-24"`

  - `"mcp-tunnels-2026-06-22"`

  - `"structured-outputs-2025-11-13"`

  - `"task-budgets-2026-03-13"`

  - `"thinking-display-updates-2026-08-18"`

  - `"mid-conversation-output-config-2026-07-01"`

  - `"thinking-binding-controls-2026-08-01"`

  - `"mid-conversation-system-clear-at-2026-08-21"`

  - `"compact-2026-09-04"`

  - `"inline-tools-2026-09-15"`

  - `"mcp-client-2026-09-15"`

  - `"ce-plugins-2026-09-01"`

  - `"spend-limit-reads-2026-09-26"`

  - `"telemetry-destinations-2026-08-11"`

  - `"webhooks-2026-10-07"`

  - `"admin-user-sign-out-2026-10-08"`

  - `"message-threads-2026-08-12"`

  - `"analytics-usage-cost-2026-08-24"`

  - `"experimental-claude-tag-2026-10-21"`

  - `"admin-ip-allowlist-2026-10-22"`

  - `"ce-claude-code-managed-settings-2026-10-06"`

  - `"ce-connectors-2026-09-16"`

  - `"ce-project-tags-2026-10-09"`

  - `"efs-2026-10-01"`

  - `"google-managed-data-controls-2026-09-01"`

  - `"mcp-client-2026-11-21"`

  - `"platform-efs-attestation-2026-11-05"`

  - `"resumption-2026-10-08"`

  - `"thinking-display-titles-2026-12-01"`

  - `"user-profiles-billing-2026-10-01"`

#### Body parameters

- `execution_identity: BetaManagedAgentsBedrockExecutionIdentityParams`

  The IAM role, in your account, that a session of this agent can take when its create-session request names no role (see the text of `execution_identity` on create session), as an object: `{"type": "aws_role", "role_arn": "<role ARN>"}`. This field is required: if a create-agent request names no role, or an empty one, Amazon Bedrock refuses it with a 400 error. This field does not limit the roles of the agent's sessions: a create-session request can name another role. It is not the execution role of the session's sandbox. Only a caller that signs in as an IAM role can send a role, so only such a caller can create an agent.

  - `BetaManagedAgentsAWSRoleExecutionIdentityParams object`

    An AWS IAM role principal.

    - `type: "aws_role"`

    - `role_arn: string`

      The IAM role's ARN, e.g. "arn:aws:iam::123456789012:role/my-agent-runner". Maximum 2048 characters.

      maxLength: 2048, pattern: ^arn:aws(-[a-z]+)*:iam::[0-9]{12}:role/[\w+=,.@/-]+$

- `model: string or BetaManagedAgentsBedrockModelConfigParams`

  Model identifier. Amazon Bedrock takes an inference profile ID, such as `us.anthropic.claude-sonnet-5-5`. The prefix of the ID, such as `us.`, `eu.` or `global.`, decides where the model runs. Amazon Bedrock refuses these with a 400 error: a Claude model name (`claude-sonnet-5-5`), an ID with no geography prefix (`anthropic.claude-sonnet-5-5`) and an inference profile ARN. Send the inference profile ID as a string, or as `id` in an object.

  - `string`

  - `BetaManagedAgentsBedrockModelConfigParams object`

    An object that defines additional configuration control over model use

    - `id: string`

      The inference profile ID of the model, such as `us.anthropic.claude-sonnet-5-5`.

      minLength: 1, maxLength: 256

    - `effort: optional "low" or "medium" or "high" or 2 more or BetaManagedAgentsEffortLow or BetaManagedAgentsEffortMedium or 3 more or null`

      How hard Claude works on each inference call. Accepts a bare level string (`"high"`) or `{"type": "high"}`. When omitted, the model's default level applies, if the model has one. An agent update that omits it and sends the stored model ID keeps the stored level, if the model still accepts that level.

      - `"low"`

        Low effort. Favors latency over reasoning depth.

      - `"medium"`

        Medium effort. Balances latency and reasoning depth.

      - `"high"`

        High effort. Favors reasoning depth.

      - `"xhigh"`

        Extra-high effort. Not all models accept this level.

      - `"max"`

        Maximum effort. Favors reasoning depth over latency.

      - `BetaManagedAgentsEffortLow object`

        Low effort. Favors latency over reasoning depth.

        - `type: "low"`

      - `BetaManagedAgentsEffortMedium object`

        Medium effort. Balances latency and reasoning depth.

        - `type: "medium"`

      - `BetaManagedAgentsEffortHigh object`

        High effort. Favors reasoning depth.

        - `type: "high"`

      - `BetaManagedAgentsEffortXHigh object`

        Extra-high effort. Not all models accept this level.

        - `type: "xhigh"`

      - `BetaManagedAgentsEffortMax object`

        Maximum effort. Favors reasoning depth over latency.

        - `type: "max"`

- `name: string`

  Human-readable name for the agent.

  minLength: 1, maxLength: 256

- `description: optional string or null`

  Description of what the agent does.

  maxLength: 2048

- `mcp_servers: optional array of BetaManagedAgentsGatewayMCPServerParams or null`

  MCP servers this agent connects to. Maximum 20. Names must be unique within the array. Every server must be referenced by an `mcp_toolset` in `tools`; unreferenced servers are rejected. Null is treated as an empty array.

  - `BetaManagedAgentsAWSAgentCoreGatewayMCPServerParams object`

    MCP server connection through an Amazon Bedrock AgentCore gateway.

    - `type: "aws_agentcore_gateway"`

    - `gateway_arn: string`

      ARN of the gateway. Each server of an agent names a different gateway.

      minLength: 1, maxLength: 2048, pattern: ^arn:aws:bedrock-agentcore:[a-z]{2}(-[a-z]+)+-[0-9]:[0-9]{12}:gateway/([0-9a-z]-?){1,48}-[0-9a-z]{10}$

    - `name: string`

      Unique name for this server, referenced by mcp_toolset configurations. 1-255 characters.

      minLength: 1, maxLength: 255

- `metadata: optional map[string]`

  Arbitrary key-value metadata. Maximum 16 pairs, keys up to 64 chars, values up to 512 chars.

- `multiagent: optional BetaManagedAgentsBedrockMultiagentParams or null`

  Multiagent orchestration configuration. Amazon Bedrock supports only the `coordinator` type: a request with any other type fails with a 400 error.

  - `BetaManagedAgentsBedrockMultiagentCoordinatorParams object`

    A coordinator topology: the session's primary thread orchestrates work by spawning session threads, each running an agent drawn from the `agents` roster.

    - `type: "coordinator"`

    - `agents: array of BetaManagedAgentsBedrockMultiagentRosterEntryParams`

      Agents the coordinator may spawn as session threads. 1–20 entries. Each entry is an agent ID string, a versioned `{"type":"agent","id","version"}` reference, or `{"type":"self"}` to allow recursive self-invocation. Entries must reference distinct agents (after resolving `self` and string forms); at most one `self`. No two entries can name agents with the same name, in any letter case. Referenced agents must exist, must not be archived, and must not themselves have `multiagent` set (depth limit 1).

      - `string`

      - `BetaManagedAgentsAgentParams object`

        Specification for an Agent. Provide a specific `version` or use the short-form `agent="agent_id"` for the most recent version

        - `type: "agent"`

        - `id: string`

          The `agent` ID.

          minLength: 1, maxLength: 128

        - `version: optional number`

          The specific `agent` version to use. Omit to use the latest version. Must be at least 1 if specified.

          format: int32

      - `BetaManagedAgentsMultiagentSelfParams object`

        Sentinel roster entry meaning "the agent that owns this configuration". Resolved server-side to a concrete agent reference.

        - `type: "self"`

- `skills: optional array of BetaManagedAgentsSandboxSkillParams or null`

  Folders of skills available to the agent. Maximum 20. Null is treated as an empty array.

  - `BetaManagedAgentsSandboxPathSkillParams object`

    A folder in the session's sandbox that contains skills. The session's agent must have the `read` tool enabled.

    - `type: "sandbox_path"`

    - `path: string`

      Absolute path of the folder. Up to 1024 printable ASCII characters, with no ".." segment and no template variable. Not `/mnt/memory` or anything under it, because sessions write there.

      minLength: 1, maxLength: 1024, pattern: ^/[\x20-\x7E]*$

  - `BetaManagedAgentsS3MountSkillParams object`

    An S3 folder that contains skills. It is mounted read-only at `mount_path` each time the session's sandbox starts. If S3 folders and files are not turned on for your account, any request that names this entry fails with a 400 error: ask your AWS contact. The session's `environment_id` must name an AgentCore Runtime on platform version V2, or an endpoint of one, and that runtime's image must be able to mount S3 folders (the Claude Managed Agents for Amazon Bedrock guide shows how to build one). Otherwise the create-session request fails with a 400 error, or every start of the sandbox fails with `s3_mount_error`. The session's agent must have the `read` tool enabled. The sandbox's execution role must be able to list and read the folder. That role is not the one in `execution_identity`.

    - `type: "s3_mount"`

    - `mount_path: string`

      Where the folder is mounted in the sandbox: a path under `/mnt/` of letters, digits, `.`, `_`, `-` and `/`, with no empty, "." or ".." segment and no trailing `/`. Up to 1024 characters, and up to 255 characters in each segment. A segment is the text between two `/`, or the text after the last `/`. Not `/mnt/workspace`, `/mnt/memory`, or anything under either.

      maxLength: 1024, pattern: ^/mnt(/[A-Za-z0-9._-]+)+$

    - `region: string`

      AWS Region of the bucket, such as `us-east-1`.

      minLength: 1, maxLength: 32, pattern: ^[a-z]{2}(-[a-z]+)+-[0-9]+$

    - `s3_uri: string`

      The S3 folder, as `s3://bucket/folder/` with one or more folder names. Up to 1024 characters, with any `{session_id}` filled in. The bucket must be a general purpose bucket. Use the bucket's name, not an access point alias. A folder name can be the template variable `{session_id}`. Send those characters as written: the service replaces them with each session's own ID when that session is created.

      maxLength: 1024, pattern: ^s3://[a-z0-9][a-z0-9.-]{1,61}[a-z0-9](/(\{session_id\}|[A-Za-z0-9][A-Za-z0-9._-]{0,254}))+/?$

- `system: optional string or null`

  System prompt for the agent.

  maxLength: 100000

- `tools: optional array of BetaManagedAgentsBedrockAgentToolParams or null`

  Tool configurations available to the agent. Maximum 256. Null is treated as an empty array. `web_fetch` and `web_search` are not supported on Amazon Bedrock: a `configs` entry that names either fails with a 400 error.

  - `BetaManagedAgentsAgentToolset20260401Params object`

    Configuration for built-in agent tools. Use this to enable or disable groups of tools available to the agent.

    - `type: "agent_toolset_20260401"`

    - `configs: optional array of BetaManagedAgentsAgentToolConfigParams`

      Per-tool configuration overrides.

      - `BetaManagedAgentsBashToolConfigParams object`

        Configuration override for the bash tool.

        - `type: optional "bash"`

        - `name: "bash"`

          Must be "bash".

        - `enabled: optional boolean or null`

          Whether this tool is enabled and available to Claude. Overrides the default_config setting.

        - `permission_policy: optional BetaManagedAgentsAlwaysAllowPolicy or BetaManagedAgentsAlwaysAskPolicy or BetaManagedAgentsAutoPolicy or null`

          Permission policy for this tool. Controls whether tool calls are auto-approved or require confirmation.

          - `BetaManagedAgentsAlwaysAllowPolicy object`

            Tool calls are automatically approved without user confirmation.

            - `type: "always_allow"`

          - `BetaManagedAgentsAlwaysAskPolicy object`

            Tool calls require user confirmation before execution.

            - `type: "always_ask"`

          - `BetaManagedAgentsAutoPolicy object`

            The server decides each tool call individually: it judges, from the tool, its input, and the session content so far, whether the call is safe to execute or high-risk, and evaluates it to allow when judged safe and to deny when judged high-risk. A call the server cannot reach a judgement on evaluates to ask, or for some causes to deny, for example when the organization is out of credits or has reached a spend limit.

            - `type: "auto"`

      - `BetaManagedAgentsEditToolConfigParams object`

        Configuration override for the edit tool.

        - `type: optional "edit"`

        - `name: "edit"`

          Must be "edit".

        - `enabled: optional boolean or null`

          Whether this tool is enabled and available to Claude. Overrides the default_config setting.

        - `permission_policy: optional BetaManagedAgentsAlwaysAllowPolicy or BetaManagedAgentsAlwaysAskPolicy or BetaManagedAgentsAutoPolicy or null`

          Permission policy for this tool. Controls whether tool calls are auto-approved or require confirmation.

          - `BetaManagedAgentsAlwaysAllowPolicy object`

            Tool calls are automatically approved without user confirmation.

          - `BetaManagedAgentsAlwaysAskPolicy object`

            Tool calls require user confirmation before execution.

          - `BetaManagedAgentsAutoPolicy object`

            The server decides each tool call individually: it judges, from the tool, its input, and the session content so far, whether the call is safe to execute or high-risk, and evaluates it to allow when judged safe and to deny when judged high-risk. A call the server cannot reach a judgement on evaluates to ask, or for some causes to deny, for example when the organization is out of credits or has reached a spend limit.

      - `BetaManagedAgentsReadToolConfigParams object`

        Configuration override for the read tool.

        - `type: optional "read"`

        - `name: "read"`

          Must be "read".

        - `enabled: optional boolean or null`

          Whether this tool is enabled and available to Claude. Overrides the default_config setting.

        - `permission_policy: optional BetaManagedAgentsAlwaysAllowPolicy or BetaManagedAgentsAlwaysAskPolicy or BetaManagedAgentsAutoPolicy or null`

          Permission policy for this tool. Controls whether tool calls are auto-approved or require confirmation.

          - `BetaManagedAgentsAlwaysAllowPolicy object`

            Tool calls are automatically approved without user confirmation.

          - `BetaManagedAgentsAlwaysAskPolicy object`

            Tool calls require user confirmation before execution.

          - `BetaManagedAgentsAutoPolicy object`

            The server decides each tool call individually: it judges, from the tool, its input, and the session content so far, whether the call is safe to execute or high-risk, and evaluates it to allow when judged safe and to deny when judged high-risk. A call the server cannot reach a judgement on evaluates to ask, or for some causes to deny, for example when the organization is out of credits or has reached a spend limit.

      - `BetaManagedAgentsWriteToolConfigParams object`

        Configuration override for the write tool.

        - `type: optional "write"`

        - `name: "write"`

          Must be "write".

        - `enabled: optional boolean or null`

          Whether this tool is enabled and available to Claude. Overrides the default_config setting.

        - `permission_policy: optional BetaManagedAgentsAlwaysAllowPolicy or BetaManagedAgentsAlwaysAskPolicy or BetaManagedAgentsAutoPolicy or null`

          Permission policy for this tool. Controls whether tool calls are auto-approved or require confirmation.

          - `BetaManagedAgentsAlwaysAllowPolicy object`

            Tool calls are automatically approved without user confirmation.

          - `BetaManagedAgentsAlwaysAskPolicy object`

            Tool calls require user confirmation before execution.

          - `BetaManagedAgentsAutoPolicy object`

            The server decides each tool call individually: it judges, from the tool, its input, and the session content so far, whether the call is safe to execute or high-risk, and evaluates it to allow when judged safe and to deny when judged high-risk. A call the server cannot reach a judgement on evaluates to ask, or for some causes to deny, for example when the organization is out of credits or has reached a spend limit.

      - `BetaManagedAgentsGlobToolConfigParams object`

        Configuration override for the glob tool.

        - `type: optional "glob"`

        - `name: "glob"`

          Must be "glob".

        - `enabled: optional boolean or null`

          Whether this tool is enabled and available to Claude. Overrides the default_config setting.

        - `permission_policy: optional BetaManagedAgentsAlwaysAllowPolicy or BetaManagedAgentsAlwaysAskPolicy or BetaManagedAgentsAutoPolicy or null`

          Permission policy for this tool. Controls whether tool calls are auto-approved or require confirmation.

          - `BetaManagedAgentsAlwaysAllowPolicy object`

            Tool calls are automatically approved without user confirmation.

          - `BetaManagedAgentsAlwaysAskPolicy object`

            Tool calls require user confirmation before execution.

          - `BetaManagedAgentsAutoPolicy object`

            The server decides each tool call individually: it judges, from the tool, its input, and the session content so far, whether the call is safe to execute or high-risk, and evaluates it to allow when judged safe and to deny when judged high-risk. A call the server cannot reach a judgement on evaluates to ask, or for some causes to deny, for example when the organization is out of credits or has reached a spend limit.

      - `BetaManagedAgentsGrepToolConfigParams object`

        Configuration override for the grep tool.

        - `type: optional "grep"`

        - `name: "grep"`

          Must be "grep".

        - `enabled: optional boolean or null`

          Whether this tool is enabled and available to Claude. Overrides the default_config setting.

        - `permission_policy: optional BetaManagedAgentsAlwaysAllowPolicy or BetaManagedAgentsAlwaysAskPolicy or BetaManagedAgentsAutoPolicy or null`

          Permission policy for this tool. Controls whether tool calls are auto-approved or require confirmation.

          - `BetaManagedAgentsAlwaysAllowPolicy object`

            Tool calls are automatically approved without user confirmation.

          - `BetaManagedAgentsAlwaysAskPolicy object`

            Tool calls require user confirmation before execution.

          - `BetaManagedAgentsAutoPolicy object`

            The server decides each tool call individually: it judges, from the tool, its input, and the session content so far, whether the call is safe to execute or high-risk, and evaluates it to allow when judged safe and to deny when judged high-risk. A call the server cannot reach a judgement on evaluates to ask, or for some causes to deny, for example when the organization is out of credits or has reached a spend limit.

      - `BetaManagedAgentsWebFetchToolConfigParams object`

        Configuration override for the web_fetch tool.

        - `type: optional "web_fetch"`

        - `name: "web_fetch"`

          Must be "web_fetch".

        - `allowed_domains: optional array of string`

          Only fetch URLs whose host is one of these domains or a subdomain of one. Each entry is a plain hostname like "docs.example.com" (no scheme, port, or path). At most 64 entries; an empty list is rejected (omit the field instead). Cannot be combined with blocked_domains.

        - `blocked_domains: optional array of string`

          Never fetch URLs whose host is one of these domains or a subdomain of one. Each entry is a plain hostname like "ads.example.com" (no scheme, port, or path). At most 64 entries; an empty list is rejected (omit the field instead). Cannot be combined with allowed_domains.

        - `enabled: optional boolean or null`

          Whether this tool is enabled and available to Claude. Overrides the default_config setting.

        - `max_content_tokens: optional number or null`

          Maximum number of tokens of fetched text content to include in context per call. Does not apply to binary content such as PDFs.

          format: int32

        - `permission_policy: optional BetaManagedAgentsAlwaysAllowPolicy or BetaManagedAgentsAlwaysAskPolicy or BetaManagedAgentsAutoPolicy or null`

          Permission policy for this tool. Controls whether tool calls are auto-approved or require confirmation.

          - `BetaManagedAgentsAlwaysAllowPolicy object`

            Tool calls are automatically approved without user confirmation.

          - `BetaManagedAgentsAlwaysAskPolicy object`

            Tool calls require user confirmation before execution.

          - `BetaManagedAgentsAutoPolicy object`

            The server decides each tool call individually: it judges, from the tool, its input, and the session content so far, whether the call is safe to execute or high-risk, and evaluates it to allow when judged safe and to deny when judged high-risk. A call the server cannot reach a judgement on evaluates to ask, or for some causes to deny, for example when the organization is out of credits or has reached a spend limit.

        - `url_sources: optional BetaManagedAgentsWebFetchURLSourcesParams or null`

          Which sources contribute URLs the tool may fetch. Omit to allow every source.

          - `client_tool_results: optional BetaManagedAgentsWebFetchURLSourceToolFilterParams or null`

            Which custom tools' results contribute URLs that may be fetched: "all" (the default), "none", or an only or except list. Each name in a list must be a custom tool in the same tools array.

            - `BetaManagedAgentsWebFetchURLSourceShorthand = "all" or "none"`

              String form of a url_sources value that has no field other than its type: "all" means {"type": "all"} and "none" means {"type": "none"}.

              - `"all"`

              - `"none"`

            - `BetaManagedAgentsWebFetchURLSourceToolFilter = BetaManagedAgentsWebFetchURLSourceAll or BetaManagedAgentsWebFetchURLSourceNone or BetaManagedAgentsWebFetchURLSourceOnly or BetaManagedAgentsWebFetchURLSourceExcept`

              Which tools' results contribute URLs that may be fetched.

              - `BetaManagedAgentsWebFetchURLSourceAll object`

                Every URL from this source may be fetched. This is the default.

                - `type: "all"`

              - `BetaManagedAgentsWebFetchURLSourceNone object`

                This source contributes no URLs that may be fetched.

                - `type: "none"`

              - `BetaManagedAgentsWebFetchURLSourceOnly object`

                Only the named tools' results contribute URLs that may be fetched.

                - `type: "only"`

                - `tools: array of BetaManagedAgentsWebFetchURLSourceToolReference`

                  The tools whose results contribute. Between 1 and 128 entries, each with a different name. An empty list is rejected; use "none" to allow no tool's results.

                  - `type: "tool_reference"`

                    Must be "tool_reference".

                  - `name: string`

                    Name of the tool. Compared exactly, so upper and lower case letters are different.

                    minLength: 1, maxLength: 128

              - `BetaManagedAgentsWebFetchURLSourceExcept object`

                Every tool's results contribute URLs that may be fetched, except the named tools' results.

                - `type: "except"`

                - `tools: array of BetaManagedAgentsWebFetchURLSourceToolReference`

                  The tools whose results do not contribute. Between 1 and 128 entries, each with a different name. An empty list is rejected; use "all" to leave out no tool's results.

                  - `type: "tool_reference"`

                    Must be "tool_reference".

                  - `name: string`

                    Name of the tool. Compared exactly, so upper and lower case letters are different.

                    minLength: 1, maxLength: 128

          - `server_tool_results: optional BetaManagedAgentsWebFetchURLSourceToolFilterParams or null`

            Which of the web_search and web_fetch tools' results contribute URLs that may be fetched: "all" (the default), "none", or an only or except list. Each name in a list must be "web_search" or "web_fetch".

          - `user_input: optional BetaManagedAgentsWebFetchURLSourceUserInputParams or null`

            Whether URLs in the text of user messages may be fetched: "all" (the default) or "none".

            - `BetaManagedAgentsWebFetchURLSourceShorthand = "all" or "none"`

              String form of a url_sources value that has no field other than its type: "all" means {"type": "all"} and "none" means {"type": "none"}.

            - `BetaManagedAgentsWebFetchURLSourceUserInput = BetaManagedAgentsWebFetchURLSourceAll or BetaManagedAgentsWebFetchURLSourceNone`

              Whether URLs in the text of user messages may be fetched.

              - `BetaManagedAgentsWebFetchURLSourceAll object`

                Every URL from this source may be fetched. This is the default.

              - `BetaManagedAgentsWebFetchURLSourceNone object`

                This source contributes no URLs that may be fetched.

      - `BetaManagedAgentsWebSearchToolConfigParams object`

        Configuration override for the web_search tool.

        - `type: optional "web_search"`

        - `name: "web_search"`

          Must be "web_search".

        - `allowed_domains: optional array of string`

          Only return search results whose host is one of these domains or a subdomain of one. Each entry is a plain hostname like "docs.example.com" (no scheme or port; an optional path suffix is accepted). At most 64 entries; an empty list is rejected (omit the field instead). Cannot be combined with blocked_domains.

        - `blocked_domains: optional array of string`

          Never return search results whose host is one of these domains or a subdomain of one. Each entry is a plain hostname like "ads.example.com" (no scheme or port; an optional path suffix is accepted). At most 64 entries; an empty list is rejected (omit the field instead). Cannot be combined with allowed_domains.

        - `enabled: optional boolean or null`

          Whether this tool is enabled and available to Claude. Overrides the default_config setting.

        - `permission_policy: optional BetaManagedAgentsAlwaysAllowPolicy or BetaManagedAgentsAlwaysAskPolicy or BetaManagedAgentsAutoPolicy or null`

          Permission policy for this tool. Controls whether tool calls are auto-approved or require confirmation.

          - `BetaManagedAgentsAlwaysAllowPolicy object`

            Tool calls are automatically approved without user confirmation.

          - `BetaManagedAgentsAlwaysAskPolicy object`

            Tool calls require user confirmation before execution.

          - `BetaManagedAgentsAutoPolicy object`

            The server decides each tool call individually: it judges, from the tool, its input, and the session content so far, whether the call is safe to execute or high-risk, and evaluates it to allow when judged safe and to deny when judged high-risk. A call the server cannot reach a judgement on evaluates to ask, or for some causes to deny, for example when the organization is out of credits or has reached a spend limit.

        - `user_location: optional BetaManagedAgentsUserLocation or null`

          Approximate user location for search result localization.

          - `type: "approximate"`

            Location precision. Only "approximate" is supported.

          - `city: optional string or null`

            City name.

            minLength: 1, maxLength: 255

          - `country: optional string or null`

            Two-letter ISO 3166-1 country code, uppercase.

            pattern: ^[A-Z]{2}$

          - `region: optional string or null`

            Region or state name.

            minLength: 1, maxLength: 255

          - `timezone: optional string or null`

            IANA timezone identifier, e.g. "America/Los_Angeles".

            minLength: 1, maxLength: 255

    - `default_config: optional BetaManagedAgentsAgentToolsetDefaultConfigParams or null`

      Default configuration applied to all tools in this set.

      - `enabled: optional boolean or null`

        Whether tools are enabled and available to Claude by default. Defaults to true if not specified.

      - `permission_policy: optional BetaManagedAgentsAlwaysAllowPolicy or BetaManagedAgentsAlwaysAskPolicy or BetaManagedAgentsAutoPolicy or null`

        Default permission policy for tools. Controls whether tool calls are auto-approved or require confirmation.

        - `BetaManagedAgentsAlwaysAllowPolicy object`

          Tool calls are automatically approved without user confirmation.

        - `BetaManagedAgentsAlwaysAskPolicy object`

          Tool calls require user confirmation before execution.

        - `BetaManagedAgentsAutoPolicy object`

          The server decides each tool call individually: it judges, from the tool, its input, and the session content so far, whether the call is safe to execute or high-risk, and evaluates it to allow when judged safe and to deny when judged high-risk. A call the server cannot reach a judgement on evaluates to ask, or for some causes to deny, for example when the organization is out of credits or has reached a spend limit.

  - `BetaManagedAgentsMCPToolsetParams object`

    Configuration for tools from an MCP server defined in `mcp_servers`.

    - `type: "mcp_toolset"`

    - `mcp_server_name: string`

      Name of the MCP server. Must match a server name from the mcp_servers array. 1-255 characters.

      minLength: 1, maxLength: 255

    - `configs: optional array of BetaManagedAgentsMCPToolConfigParams`

      Per-tool configuration overrides.

      - `name: string`

        Name of the MCP tool to configure. 1-128 characters.

        minLength: 1, maxLength: 128

      - `enabled: optional boolean or null`

        Whether this tool is enabled. Overrides the `default_config` setting.

      - `permission_policy: optional BetaManagedAgentsAlwaysAllowPolicy or BetaManagedAgentsAlwaysAskPolicy or BetaManagedAgentsAutoPolicy or null`

        Permission policy for this tool. Overrides the `default_config` setting.

        - `BetaManagedAgentsAlwaysAllowPolicy object`

          Tool calls are automatically approved without user confirmation.

        - `BetaManagedAgentsAlwaysAskPolicy object`

          Tool calls require user confirmation before execution.

        - `BetaManagedAgentsAutoPolicy object`

          The server decides each tool call individually: it judges, from the tool, its input, and the session content so far, whether the call is safe to execute or high-risk, and evaluates it to allow when judged safe and to deny when judged high-risk. A call the server cannot reach a judgement on evaluates to ask, or for some causes to deny, for example when the organization is out of credits or has reached a spend limit.

    - `default_config: optional BetaManagedAgentsMCPToolsetDefaultConfigParams or null`

      Default configuration for all tools from this server.

      - `enabled: optional boolean or null`

        Whether tools are enabled by default. Defaults to true if not specified.

      - `permission_policy: optional BetaManagedAgentsAlwaysAllowPolicy or BetaManagedAgentsAlwaysAskPolicy or BetaManagedAgentsAutoPolicy or null`

        Default permission policy for tools from this server.

        - `BetaManagedAgentsAlwaysAllowPolicy object`

          Tool calls are automatically approved without user confirmation.

        - `BetaManagedAgentsAlwaysAskPolicy object`

          Tool calls require user confirmation before execution.

        - `BetaManagedAgentsAutoPolicy object`

          The server decides each tool call individually: it judges, from the tool, its input, and the session content so far, whether the call is safe to execute or high-risk, and evaluates it to allow when judged safe and to deny when judged high-risk. A call the server cannot reach a judgement on evaluates to ask, or for some causes to deny, for example when the organization is out of credits or has reached a spend limit.

  - `BetaManagedAgentsCustomToolParams object`

    A custom tool that the API client runs rather than the agent. Calls reach the client as `agent.custom_tool_use` events, and each event says what the client does next. The tool's `permission_policy` sets how the server decides each call: it allows the call (`always_allow`), asks for a `user.tool_confirmation` first (`always_ask`), or judges each call and can allow it, ask or refuse it (`auto`).

    - `type: "custom"`

    - `description: string`

      Description of what the tool does, shown to the agent to help it decide when to use the tool.

      minLength: 1

    - `input_schema: BetaManagedAgentsCustomToolInputSchema`

      JSON Schema defining the expected input parameters for the tool.

      - `type: "object"`

      - `properties: optional map[unknown] or null`

      - `required: optional array of string or null`

    - `name: string`

      Unique name for the tool. 1-128 characters; letters, digits, underscores, and hyphens.

      minLength: 1, maxLength: 128, pattern: ^[a-zA-Z0-9_-]{1,128}$

    - `permission_policy: optional BetaManagedAgentsAlwaysAllowPolicy or BetaManagedAgentsAlwaysAskPolicy or BetaManagedAgentsAutoPolicy or null`

      Permission policy for this tool, evaluated by the server for each call. The decision is in `evaluated_permission` on the call's `agent.custom_tool_use` event. On allow the client runs the tool and sends `user.custom_tool_result`. On ask the client first answers with `user.tool_confirmation` naming the event id and, if it allowed the call, runs the tool and sends `user.custom_tool_result` for the same id. On deny the client does not run the tool: the server closes the call with an error result itself, any result the client sends for that id has no effect, and the agent continues. Defaults to always_allow.

      - `BetaManagedAgentsAlwaysAllowPolicy object`

        Tool calls are automatically approved without user confirmation.

      - `BetaManagedAgentsAlwaysAskPolicy object`

        Tool calls require user confirmation before execution.

      - `BetaManagedAgentsAutoPolicy object`

        The server decides each tool call individually: it judges, from the tool, its input, and the session content so far, whether the call is safe to execute or high-risk, and evaluates it to allow when judged safe and to deny when judged high-risk. A call the server cannot reach a judgement on evaluates to ask, or for some causes to deny, for example when the organization is out of credits or has reached a spend limit.

  - `BetaManagedAgentsMemoryToolset20261030Params object`

    Gives an agent the memory tools, through which it reads and writes the memory stores attached to its session. An entry with `type` alone enables every memory tool with `always_allow`.

    A thread is offered a memory tool only if its own agent's entry enables it and the session has a `memory_store` resource. A writing tool also needs a store attached `read_write`.

    - `type: "memory_toolset_20261030"`

    - `configs: optional array of BetaManagedAgentsMemoryToolConfigParams or null`

      Per-tool configuration overrides. Null is treated as an empty array.

      - `type: optional BetaManagedAgentsMemoryToolName`

        Optional. Must equal `name`.

        - `"memory_list"`

        - `"memory_read"`

        - `"memory_search"`

        - `"memory_write"`

        - `"memory_str_replace"`

        - `"memory_append"`

        - `"memory_delete"`

      - `name: BetaManagedAgentsMemoryToolName`

        The memory tool this entry configures. At most one entry per tool.

      - `enabled: optional boolean or null`

        Whether this tool is enabled and available to Claude. Overrides the default_config setting.

      - `permission_policy: optional BetaManagedAgentsAlwaysAllowPolicy or BetaManagedAgentsAlwaysAskPolicy or BetaManagedAgentsAutoPolicy or null`

        Permission policy for this tool. Overrides the default_config setting.

        - `BetaManagedAgentsAlwaysAllowPolicy object`

          Tool calls are automatically approved without user confirmation.

        - `BetaManagedAgentsAlwaysAskPolicy object`

          Tool calls require user confirmation before execution.

        - `BetaManagedAgentsAutoPolicy object`

          The server decides each tool call individually: it judges, from the tool, its input, and the session content so far, whether the call is safe to execute or high-risk, and evaluates it to allow when judged safe and to deny when judged high-risk. A call the server cannot reach a judgement on evaluates to ask, or for some causes to deny, for example when the organization is out of credits or has reached a spend limit.

    - `default_config: optional BetaManagedAgentsAgentToolsetDefaultConfigParams or null`

      Default configuration applied to all tools in this set. Defaults: `enabled` true, `permission_policy` `always_allow`.

#### Returns

- `BetaManagedAgentsBedrockAgent object`

  A Managed Agents `agent` on Amazon Bedrock.

  - `type: "agent"`

  - `id: string`

    Unique identifier of the agent.

    pattern: ^agent_(local_)?01[1-9A-HJ-NP-Za-km-z]{22}$

  - `archived_at: string or null`

    When the agent was archived. Null if not archived.

    format: date-time

  - `created_at: string`

    When version 1 was created. The same on every version.

    format: date-time

  - `created_by: BetaManagedAgentsCallerIdentity or null`

    The caller that created the agent. The same on every version. Null when no creator was recorded.

    - `BetaManagedAgentsPersonActor object`

      A person who signed in through an identity provider.

      - `type: "person_actor"`

      - `issuer: string`

        The person's identity provider.

        maxLength: 512

      - `subject: string`

        The person's subject at that identity provider.

        maxLength: 1024

    - `BetaManagedAgentsRoleActor object`

      An IAM role.

      - `type: "role_actor"`

      - `arn: string`

        The IAM role's ARN.

        maxLength: 768

      - `role_id: string`

        The IAM role's unique ID.

        maxLength: 128

    - `BetaManagedAgentsIAMUserActor object`

      An IAM user.

      - `type: "iam_user_actor"`

      - `arn: string`

        The IAM user's ARN at the time of the request. Renaming the user changes its ARN and not its ID.

        maxLength: 768

      - `iam_user_id: string`

        The IAM user's unique ID.

        maxLength: 128

    - `BetaManagedAgentsRootUserActor object`

      The root user of an AWS account.

      - `type: "root_user_actor"`

      - `arn: string`

        The root user's ARN.

        maxLength: 768

  - `description: string or null`

    Description of what the agent does. Null until set.

  - `mcp_servers: array of BetaManagedAgentsGatewayMCPServer`

    MCP servers the agent connects to.

    - `BetaManagedAgentsAWSAgentCoreGatewayMCPServer object`

      MCP server connection through an Amazon Bedrock AgentCore gateway as returned in API responses.

      - `type: "aws_agentcore_gateway"`

      - `gateway_arn: string`

        ARN of the gateway.

      - `name: string`

        Unique name of this server, referenced by mcp_toolset configurations.

  - `metadata: map[string]`

    Arbitrary key-value metadata.

  - `model: BetaManagedAgentsModelConfig`

    Model the agent uses.

    - `id: BetaManagedAgentsModel`

      The model that will power your agent.

      See [models](https://docs.anthropic.com/en/docs/models-overview) for additional details and options.

      - `"claude-opus-5-6"`

        Powerful intelligence for coding, knowledge work, and long-running agents

      - `"claude-sonnet-5-6"`

        Efficient model for coding and agents

      - `"claude-fable-5-2"`

        Built for the most ambitious work in coding, enterprise workflows, and the sciences

      - `"claude-haiku-5-5"`

        Fastest model for high-volume, real-time tasks

      - `"claude-sonnet-5-5"`

        Efficient model for coding and agents

      - `"claude-opus-5-5"`

        Powerful intelligence for coding, knowledge work, and long-running agents

      - `"claude-fable-5-1"`

        Frontier intelligence for ambitious tasks across coding, scientific discovery, and enterprise workflows

      - `"claude-sonnet-5"`

        Efficient model for coding and agents

      - `"claude-fable-5"`

        Next generation of intelligence for the hardest knowledge work and coding problems

      - `"claude-opus-5"`

        Powerful intelligence for long-running agents and coding

      - `"claude-opus-4-8"`

        Powerful intelligence for long-running agents and coding

      - `"claude-opus-4-7"`

        Powerful intelligence for long-running agents and coding

      - `"claude-opus-4-6"`

        Powerful intelligence for long-running agents and coding

      - `"claude-sonnet-4-6"`

        Best combination of speed and intelligence

      - `"claude-haiku-4-5"`

      - `"claude-haiku-4-5-20251001"`

      - `"claude-opus-4-5"`

        **Deprecated**: Will reach end-of-life on January 22, 2027. Please migrate to claude-opus-5-5. Visit https://docs.anthropic.com/en/docs/resources/model-deprecations for more information.

        Powerful intelligence for long-running agents and coding

      - `"claude-opus-4-5-20251101"`

        **Deprecated**: Will reach end-of-life on January 22, 2027. Please migrate to claude-opus-5-5. Visit https://docs.anthropic.com/en/docs/resources/model-deprecations for more information.

        Powerful intelligence for long-running agents and coding

      - `string`

    - `effort: optional BetaManagedAgentsEffortLow or BetaManagedAgentsEffortMedium or BetaManagedAgentsEffortHigh or 2 more`

      How hard Claude works on each inference call. One of `low`, `medium`, `high`, `xhigh`, `max`. Always present; resolved to the per-model default at save time when not supplied.

      - `BetaManagedAgentsEffortLow object`

        Low effort. Favors latency over reasoning depth.

        - `type: "low"`

      - `BetaManagedAgentsEffortMedium object`

        Medium effort. Balances latency and reasoning depth.

        - `type: "medium"`

      - `BetaManagedAgentsEffortHigh object`

        High effort. Favors reasoning depth.

        - `type: "high"`

      - `BetaManagedAgentsEffortXHigh object`

        Extra-high effort. Not all models accept this level.

        - `type: "xhigh"`

      - `BetaManagedAgentsEffortMax object`

        Maximum effort. Favors reasoning depth over latency.

        - `type: "max"`

    - `inference_geo: optional string`

      Geographic region for model inference. When unset, requests fall through to the workspace's default_inference_geo.

    - `speed: optional "standard" or "fast"`

      Inference speed mode. `fast` provides significantly faster output token generation at premium pricing. Defaults to `standard`. Not all models support `fast`; invalid combinations are rejected at create time.

      - `"standard"`

      - `"fast"`

  - `multiagent: BetaManagedAgentsBedrockMultiagent or null`

    Multiagent orchestration configuration. Null when the agent is single-threaded.

    - `BetaManagedAgentsBedrockMultiagentCoordinator object`

      Resolved coordinator topology with a concrete agent roster.

      - `type: "coordinator"`

      - `agents: array of BetaManagedAgentsBedrockMultiagentRosterEntry`

        Agents the coordinator may spawn as session threads, each resolved to a specific version.

        - `BetaManagedAgentsAgentReference object`

          A resolved agent reference with a concrete version.

          - `type: "agent"`

          - `id: string`

          - `version: number`

            format: int32

  - `name: string`

    Human-readable name of the agent.

  - `resource_arn: string or null`

    ARN of the agent itself, not of an IAM role. It never changes. Null for an agent that was created without one.

    maxLength: 512

  - `skills: array of BetaManagedAgentsSandboxSkill`

    Folders of skills available to the agent.

    - `BetaManagedAgentsSandboxPathSkill object`

      A folder in the session's sandbox that contains skills, as returned in API responses.

      - `type: "sandbox_path"`

      - `path: string`

        Absolute path of the folder.

    - `BetaManagedAgentsS3MountSkill object`

      An S3 folder that contains skills, as returned in API responses.

      - `type: "s3_mount"`

      - `mount_path: string`

        Where the folder is mounted in the sandbox.

      - `region: string`

        AWS Region of the bucket.

      - `s3_uri: string`

        The S3 folder, with exactly one trailing `/`. `{session_id}` is returned as written.

  - `system: string or null`

    System prompt. Null until set.

  - `tools: array of BetaManagedAgentsBedrockAgentTool`

    Tool configurations available to the agent, with every default filled in.

    - `BetaManagedAgentsAgentToolset20260401 object`

      - `type: "agent_toolset_20260401"`

      - `configs: array of BetaManagedAgentsAgentToolConfig`

        - `BetaManagedAgentsBashToolConfig object`

          Configuration for the bash tool.

          - `type: "bash"`

          - `enabled: boolean`

          - `name: "bash"`

          - `permission_policy: BetaManagedAgentsAlwaysAllowPolicy or BetaManagedAgentsAlwaysAskPolicy or BetaManagedAgentsAutoPolicy`

            Permission policy for tool execution.

            - `BetaManagedAgentsAlwaysAllowPolicy object`

              Tool calls are automatically approved without user confirmation.

              - `type: "always_allow"`

            - `BetaManagedAgentsAlwaysAskPolicy object`

              Tool calls require user confirmation before execution.

              - `type: "always_ask"`

            - `BetaManagedAgentsAutoPolicy object`

              The server decides each tool call individually: it judges, from the tool, its input, and the session content so far, whether the call is safe to execute or high-risk, and evaluates it to allow when judged safe and to deny when judged high-risk. A call the server cannot reach a judgement on evaluates to ask, or for some causes to deny, for example when the organization is out of credits or has reached a spend limit.

              - `type: "auto"`

        - `BetaManagedAgentsEditToolConfig object`

          Configuration for the edit tool.

          - `type: "edit"`

          - `enabled: boolean`

          - `name: "edit"`

          - `permission_policy: BetaManagedAgentsAlwaysAllowPolicy or BetaManagedAgentsAlwaysAskPolicy or BetaManagedAgentsAutoPolicy`

            Permission policy for tool execution.

            - `BetaManagedAgentsAlwaysAllowPolicy object`

              Tool calls are automatically approved without user confirmation.

            - `BetaManagedAgentsAlwaysAskPolicy object`

              Tool calls require user confirmation before execution.

            - `BetaManagedAgentsAutoPolicy object`

              The server decides each tool call individually: it judges, from the tool, its input, and the session content so far, whether the call is safe to execute or high-risk, and evaluates it to allow when judged safe and to deny when judged high-risk. A call the server cannot reach a judgement on evaluates to ask, or for some causes to deny, for example when the organization is out of credits or has reached a spend limit.

        - `BetaManagedAgentsReadToolConfig object`

          Configuration for the read tool.

          - `type: "read"`

          - `enabled: boolean`

          - `name: "read"`

          - `permission_policy: BetaManagedAgentsAlwaysAllowPolicy or BetaManagedAgentsAlwaysAskPolicy or BetaManagedAgentsAutoPolicy`

            Permission policy for tool execution.

            - `BetaManagedAgentsAlwaysAllowPolicy object`

              Tool calls are automatically approved without user confirmation.

            - `BetaManagedAgentsAlwaysAskPolicy object`

              Tool calls require user confirmation before execution.

            - `BetaManagedAgentsAutoPolicy object`

              The server decides each tool call individually: it judges, from the tool, its input, and the session content so far, whether the call is safe to execute or high-risk, and evaluates it to allow when judged safe and to deny when judged high-risk. A call the server cannot reach a judgement on evaluates to ask, or for some causes to deny, for example when the organization is out of credits or has reached a spend limit.

        - `BetaManagedAgentsWriteToolConfig object`

          Configuration for the write tool.

          - `type: "write"`

          - `enabled: boolean`

          - `name: "write"`

          - `permission_policy: BetaManagedAgentsAlwaysAllowPolicy or BetaManagedAgentsAlwaysAskPolicy or BetaManagedAgentsAutoPolicy`

            Permission policy for tool execution.

            - `BetaManagedAgentsAlwaysAllowPolicy object`

              Tool calls are automatically approved without user confirmation.

            - `BetaManagedAgentsAlwaysAskPolicy object`

              Tool calls require user confirmation before execution.

            - `BetaManagedAgentsAutoPolicy object`

              The server decides each tool call individually: it judges, from the tool, its input, and the session content so far, whether the call is safe to execute or high-risk, and evaluates it to allow when judged safe and to deny when judged high-risk. A call the server cannot reach a judgement on evaluates to ask, or for some causes to deny, for example when the organization is out of credits or has reached a spend limit.

        - `BetaManagedAgentsGlobToolConfig object`

          Configuration for the glob tool.

          - `type: "glob"`

          - `enabled: boolean`

          - `name: "glob"`

          - `permission_policy: BetaManagedAgentsAlwaysAllowPolicy or BetaManagedAgentsAlwaysAskPolicy or BetaManagedAgentsAutoPolicy`

            Permission policy for tool execution.

            - `BetaManagedAgentsAlwaysAllowPolicy object`

              Tool calls are automatically approved without user confirmation.

            - `BetaManagedAgentsAlwaysAskPolicy object`

              Tool calls require user confirmation before execution.

            - `BetaManagedAgentsAutoPolicy object`

              The server decides each tool call individually: it judges, from the tool, its input, and the session content so far, whether the call is safe to execute or high-risk, and evaluates it to allow when judged safe and to deny when judged high-risk. A call the server cannot reach a judgement on evaluates to ask, or for some causes to deny, for example when the organization is out of credits or has reached a spend limit.

        - `BetaManagedAgentsGrepToolConfig object`

          Configuration for the grep tool.

          - `type: "grep"`

          - `enabled: boolean`

          - `name: "grep"`

          - `permission_policy: BetaManagedAgentsAlwaysAllowPolicy or BetaManagedAgentsAlwaysAskPolicy or BetaManagedAgentsAutoPolicy`

            Permission policy for tool execution.

            - `BetaManagedAgentsAlwaysAllowPolicy object`

              Tool calls are automatically approved without user confirmation.

            - `BetaManagedAgentsAlwaysAskPolicy object`

              Tool calls require user confirmation before execution.

            - `BetaManagedAgentsAutoPolicy object`

              The server decides each tool call individually: it judges, from the tool, its input, and the session content so far, whether the call is safe to execute or high-risk, and evaluates it to allow when judged safe and to deny when judged high-risk. A call the server cannot reach a judgement on evaluates to ask, or for some causes to deny, for example when the organization is out of credits or has reached a spend limit.

        - `BetaManagedAgentsWebFetchToolConfig object`

          Configuration for the web_fetch tool.

          - `type: "web_fetch"`

          - `enabled: boolean`

          - `name: "web_fetch"`

          - `permission_policy: BetaManagedAgentsAlwaysAllowPolicy or BetaManagedAgentsAlwaysAskPolicy or BetaManagedAgentsAutoPolicy`

            Permission policy for tool execution.

            - `BetaManagedAgentsAlwaysAllowPolicy object`

              Tool calls are automatically approved without user confirmation.

            - `BetaManagedAgentsAlwaysAskPolicy object`

              Tool calls require user confirmation before execution.

            - `BetaManagedAgentsAutoPolicy object`

              The server decides each tool call individually: it judges, from the tool, its input, and the session content so far, whether the call is safe to execute or high-risk, and evaluates it to allow when judged safe and to deny when judged high-risk. A call the server cannot reach a judgement on evaluates to ask, or for some causes to deny, for example when the organization is out of credits or has reached a spend limit.

          - `url_sources: BetaManagedAgentsWebFetchURLSources or null`

            Which sources contribute URLs the tool may fetch, always in the object form. Null when not set, which allows every source.

            - `client_tool_results: BetaManagedAgentsWebFetchURLSourceToolFilter or null`

              Which custom tools' results contribute URLs that may be fetched. Null when not set, which allows every custom tool's results.

              - `BetaManagedAgentsWebFetchURLSourceAll object`

                Every URL from this source may be fetched. This is the default.

                - `type: "all"`

              - `BetaManagedAgentsWebFetchURLSourceNone object`

                This source contributes no URLs that may be fetched.

                - `type: "none"`

              - `BetaManagedAgentsWebFetchURLSourceOnly object`

                Only the named tools' results contribute URLs that may be fetched.

                - `type: "only"`

                - `tools: array of BetaManagedAgentsWebFetchURLSourceToolReference`

                  The tools whose results contribute. Between 1 and 128 entries, each with a different name. An empty list is rejected; use "none" to allow no tool's results.

                  - `type: "tool_reference"`

                    Must be "tool_reference".

                  - `name: string`

                    Name of the tool. Compared exactly, so upper and lower case letters are different.

                    minLength: 1, maxLength: 128

              - `BetaManagedAgentsWebFetchURLSourceExcept object`

                Every tool's results contribute URLs that may be fetched, except the named tools' results.

                - `type: "except"`

                - `tools: array of BetaManagedAgentsWebFetchURLSourceToolReference`

                  The tools whose results do not contribute. Between 1 and 128 entries, each with a different name. An empty list is rejected; use "all" to leave out no tool's results.

                  - `type: "tool_reference"`

                    Must be "tool_reference".

                  - `name: string`

                    Name of the tool. Compared exactly, so upper and lower case letters are different.

                    minLength: 1, maxLength: 128

            - `server_tool_results: BetaManagedAgentsWebFetchURLSourceToolFilter or null`

              Which of the web_search and web_fetch tools' results contribute URLs that may be fetched. Null when not set, which allows both.

            - `user_input: BetaManagedAgentsWebFetchURLSourceUserInput or null`

              Whether URLs in the text of user messages may be fetched. Null when not set, which allows them.

              - `BetaManagedAgentsWebFetchURLSourceAll object`

                Every URL from this source may be fetched. This is the default.

              - `BetaManagedAgentsWebFetchURLSourceNone object`

                This source contributes no URLs that may be fetched.

          - `allowed_domains: optional array of string`

          - `blocked_domains: optional array of string`

          - `max_content_tokens: optional number or null`

            format: int32

        - `BetaManagedAgentsWebSearchToolConfig object`

          Configuration for the web_search tool.

          - `type: "web_search"`

          - `enabled: boolean`

          - `name: "web_search"`

          - `permission_policy: BetaManagedAgentsAlwaysAllowPolicy or BetaManagedAgentsAlwaysAskPolicy or BetaManagedAgentsAutoPolicy`

            Permission policy for tool execution.

            - `BetaManagedAgentsAlwaysAllowPolicy object`

              Tool calls are automatically approved without user confirmation.

            - `BetaManagedAgentsAlwaysAskPolicy object`

              Tool calls require user confirmation before execution.

            - `BetaManagedAgentsAutoPolicy object`

              The server decides each tool call individually: it judges, from the tool, its input, and the session content so far, whether the call is safe to execute or high-risk, and evaluates it to allow when judged safe and to deny when judged high-risk. A call the server cannot reach a judgement on evaluates to ask, or for some causes to deny, for example when the organization is out of credits or has reached a spend limit.

          - `allowed_domains: optional array of string`

          - `blocked_domains: optional array of string`

          - `user_location: optional BetaManagedAgentsUserLocation or null`

            Approximate user location for search result localization.

            - `type: "approximate"`

              Location precision. Only "approximate" is supported.

            - `city: optional string or null`

              City name.

              minLength: 1, maxLength: 255

            - `country: optional string or null`

              Two-letter ISO 3166-1 country code, uppercase.

              pattern: ^[A-Z]{2}$

            - `region: optional string or null`

              Region or state name.

              minLength: 1, maxLength: 255

            - `timezone: optional string or null`

              IANA timezone identifier, e.g. "America/Los_Angeles".

              minLength: 1, maxLength: 255

      - `default_config: BetaManagedAgentsAgentToolsetDefaultConfig`

        Resolved default configuration for agent tools.

        - `enabled: boolean`

        - `permission_policy: BetaManagedAgentsAlwaysAllowPolicy or BetaManagedAgentsAlwaysAskPolicy or BetaManagedAgentsAutoPolicy`

          Permission policy for tool execution.

          - `BetaManagedAgentsAlwaysAllowPolicy object`

            Tool calls are automatically approved without user confirmation.

          - `BetaManagedAgentsAlwaysAskPolicy object`

            Tool calls require user confirmation before execution.

          - `BetaManagedAgentsAutoPolicy object`

            The server decides each tool call individually: it judges, from the tool, its input, and the session content so far, whether the call is safe to execute or high-risk, and evaluates it to allow when judged safe and to deny when judged high-risk. A call the server cannot reach a judgement on evaluates to ask, or for some causes to deny, for example when the organization is out of credits or has reached a spend limit.

    - `BetaManagedAgentsMCPToolset object`

      - `type: "mcp_toolset"`

      - `configs: array of BetaManagedAgentsMCPToolConfig`

        - `enabled: boolean`

        - `name: string`

        - `permission_policy: BetaManagedAgentsAlwaysAllowPolicy or BetaManagedAgentsAlwaysAskPolicy or BetaManagedAgentsAutoPolicy`

          Permission policy for tool execution.

          - `BetaManagedAgentsAlwaysAllowPolicy object`

            Tool calls are automatically approved without user confirmation.

          - `BetaManagedAgentsAlwaysAskPolicy object`

            Tool calls require user confirmation before execution.

          - `BetaManagedAgentsAutoPolicy object`

            The server decides each tool call individually: it judges, from the tool, its input, and the session content so far, whether the call is safe to execute or high-risk, and evaluates it to allow when judged safe and to deny when judged high-risk. A call the server cannot reach a judgement on evaluates to ask, or for some causes to deny, for example when the organization is out of credits or has reached a spend limit.

      - `default_config: BetaManagedAgentsMCPToolsetDefaultConfig`

        Resolved default configuration for all tools from an MCP server.

        - `enabled: boolean`

        - `permission_policy: BetaManagedAgentsAlwaysAllowPolicy or BetaManagedAgentsAlwaysAskPolicy or BetaManagedAgentsAutoPolicy`

          Permission policy for tool execution.

          - `BetaManagedAgentsAlwaysAllowPolicy object`

            Tool calls are automatically approved without user confirmation.

          - `BetaManagedAgentsAlwaysAskPolicy object`

            Tool calls require user confirmation before execution.

          - `BetaManagedAgentsAutoPolicy object`

            The server decides each tool call individually: it judges, from the tool, its input, and the session content so far, whether the call is safe to execute or high-risk, and evaluates it to allow when judged safe and to deny when judged high-risk. A call the server cannot reach a judgement on evaluates to ask, or for some causes to deny, for example when the organization is out of credits or has reached a spend limit.

      - `mcp_server_name: string`

    - `BetaManagedAgentsCustomTool object`

      A custom tool as returned in API responses.

      - `type: "custom"`

      - `description: string`

      - `input_schema: BetaManagedAgentsCustomToolInputSchema`

        JSON Schema for custom tool input parameters.

        - `type: "object"`

        - `properties: optional map[unknown] or null`

        - `required: optional array of string or null`

      - `name: string`

      - `permission_policy: optional BetaManagedAgentsAlwaysAllowPolicy or BetaManagedAgentsAlwaysAskPolicy or BetaManagedAgentsAutoPolicy`

        Permission policy for this tool. Can be absent when none was set, which means always_allow.

        - `BetaManagedAgentsAlwaysAllowPolicy object`

          Tool calls are automatically approved without user confirmation.

        - `BetaManagedAgentsAlwaysAskPolicy object`

          Tool calls require user confirmation before execution.

        - `BetaManagedAgentsAutoPolicy object`

          The server decides each tool call individually: it judges, from the tool, its input, and the session content so far, whether the call is safe to execute or high-risk, and evaluates it to allow when judged safe and to deny when judged high-risk. A call the server cannot reach a judgement on evaluates to ask, or for some causes to deny, for example when the organization is out of credits or has reached a spend limit.

    - `BetaManagedAgentsMemoryToolset20261030 object`

      The memory toolset of an agent, with every default filled in.

      - `type: "memory_toolset_20261030"`

      - `configs: array of BetaManagedAgentsMemoryToolConfig`

        The entries the request sent, in its order. Empty if it sent none.

        - `type: BetaManagedAgentsMemoryToolName`

          The same value as `name`.

          - `"memory_list"`

          - `"memory_read"`

          - `"memory_search"`

          - `"memory_write"`

          - `"memory_str_replace"`

          - `"memory_append"`

          - `"memory_delete"`

        - `enabled: boolean`

        - `name: BetaManagedAgentsMemoryToolName`

          Memory tool identifier. `memory_list`, `memory_read` and `memory_search` read. `memory_write`, `memory_str_replace`, `memory_append` and `memory_delete` write.

        - `permission_policy: BetaManagedAgentsAlwaysAllowPolicy or BetaManagedAgentsAlwaysAskPolicy or BetaManagedAgentsAutoPolicy`

          Permission policy for tool execution.

          - `BetaManagedAgentsAlwaysAllowPolicy object`

            Tool calls are automatically approved without user confirmation.

          - `BetaManagedAgentsAlwaysAskPolicy object`

            Tool calls require user confirmation before execution.

          - `BetaManagedAgentsAutoPolicy object`

            The server decides each tool call individually: it judges, from the tool, its input, and the session content so far, whether the call is safe to execute or high-risk, and evaluates it to allow when judged safe and to deny when judged high-risk. A call the server cannot reach a judgement on evaluates to ask, or for some causes to deny, for example when the organization is out of credits or has reached a spend limit.

      - `default_config: BetaManagedAgentsAgentToolsetDefaultConfig`

        Resolved default configuration for agent tools.

  - `updated_at: string`

    When this version was written.

    format: date-time

  - `version: number`

    The agent's current version. Starts at 1 and increments when an update changes the agent.

    format: int32

  - `execution_identity: optional BetaManagedAgentsBedrockExecutionIdentity or null`

    The IAM role that a session of this agent can take when its create-session request names no role (see the text of `execution_identity` on create session), as an object: `{"type": "aws_role", "role_arn": "<role ARN>"}`. This field does not limit the roles of the agent's sessions: a create-session request can name another role. It is not the execution role of the session's sandbox. This field is null only for an agent that was stored with no role, which no request can create.

    - `BetaManagedAgentsAWSRoleExecutionIdentity object`

      An AWS IAM role principal as returned in API responses.

      - `type: "aws_role"`

      - `role_arn: string`

        The IAM role's ARN.

#### Example

```bash
curl https://bedrock.$AWS_REGION.amazonaws.com/anthropic/v1/agents \
    -H 'Content-Type: application/json' \
    -H 'anthropic-version: 2026-10-21' \
    -H 'anthropic-beta: managed-agents-2026-04-01' \
    --aws-sigv4 "aws:amz:$AWS_REGION:bedrock" \
    --user "$AWS_ACCESS_KEY_ID:$AWS_SECRET_ACCESS_KEY" \
    -H "x-amz-security-token: $AWS_SESSION_TOKEN" \
    -d '{
          "execution_identity": {
            "role_arn": "arn:aws:iam::111122223333:role/ExampleAgentRole",
            "type": "aws_role"
          },
          "model": "us.anthropic.claude-sonnet-5-5",
          "name": "My First Agent",
          "description": "A general-purpose starter agent.",
          "metadata": {
            "foo": "bar"
          },
          "skills": [
            {
              "path": "/workspace/skills",
              "type": "sandbox_path"
            }
          ],
          "system": "You are a general-purpose agent that can research, write code, run commands, and use connected tools to complete the user'\''s task end to end.",
          "tools": [
            {
              "type": "agent_toolset_20260401"
            }
          ]
        }'
```

##### Response (200)

```json
{
  "id": "agent_011CZkYpogX7uDKUyvBTophP",
  "archived_at": null,
  "created_at": "2026-03-15T10:00:00Z",
  "created_by": {
    "arn": "arn:aws:iam::111122223333:role/ExampleRole",
    "role_id": "AROAEXAMPLEID",
    "type": "role_actor"
  },
  "description": "A general-purpose starter agent.",
  "mcp_servers": [
    {
      "gateway_arn": "arn:aws:bedrock-agentcore:us-east-1:111122223333:gateway/example-gateway-a1b2c3d4e5",
      "name": "example-mcp",
      "type": "aws_agentcore_gateway"
    }
  ],
  "metadata": {
    "foo": "bar"
  },
  "model": {
    "id": "us.anthropic.claude-sonnet-5-5",
    "effort": {
      "type": "low"
    },
    "inference_geo": "inference_geo",
    "speed": "standard"
  },
  "multiagent": null,
  "name": "My First Agent",
  "resource_arn": null,
  "skills": [
    {
      "path": "/workspace/skills",
      "type": "sandbox_path"
    }
  ],
  "system": "You are a general-purpose agent that can research, write code, run commands, and use connected tools to complete the user's task end to end.",
  "tools": [
    {
      "configs": [],
      "default_config": {
        "enabled": true,
        "permission_policy": {
          "type": "always_ask"
        }
      },
      "type": "agent_toolset_20260401"
    },
    {
      "configs": [],
      "default_config": {
        "enabled": true,
        "permission_policy": {
          "type": "always_ask"
        }
      },
      "mcp_server_name": "example-mcp",
      "type": "mcp_toolset"
    }
  ],
  "type": "agent",
  "updated_at": "2026-03-15T10:00:00Z",
  "version": 1,
  "execution_identity": {
    "role_arn": "arn:aws:iam::111122223333:role/ExampleAgentRole",
    "type": "aws_role"
  }
}
```

### List Agents

**GET** `/anthropic/v1/agents`

List Agents

#### Query parameters

- `"created_at[gte]": optional string`

  Return agents created at or after this time (inclusive).

  format: date-time

- `"created_at[lte]": optional string`

  Return agents created at or before this time (inclusive).

  format: date-time

- `include_archived: optional boolean`

  Include archived agents in results. Defaults to false.

- `limit: optional number`

  Maximum results per page. Default 20, maximum 100.

  format: int32, maximum: 100

- `page: optional string`

  Opaque pagination cursor from a previous response.

#### Headers

- `"anthropic-version": optional string`

  The version of the Claude API you want to use.

  Read more about versioning and our version history [here](https://platform.claude.com/docs/en/api/versioning?sdk=http).

- `"anthropic-beta": optional array of AnthropicBeta`

  This endpoint is in beta: requests must send `managed-agents-2026-04-01` in this header.

  - `string`

  - `"computer-use-2024-10-22"`

  - `"computer-use-2025-01-24"`

  - `"output-128k-2025-02-19"`

  - `"mcp-client-2025-04-04"`

  - `"mcp-client-2025-11-20"`

  - `"dev-full-thinking-2025-05-14"`

  - `"interleaved-thinking-2025-05-14"`

  - `"code-execution-2025-05-22"`

  - `"context-1m-2025-08-07"`

  - `"context-management-2025-06-27"`

  - `"model-context-window-exceeded-2025-08-26"`

  - `"fast-mode-2026-02-01"`

  - `"output-300k-2026-03-24"`

  - `"user-profiles-2026-03-24"`

  - `"user-profiles-2026-08-18"`

  - `"user-profiles-2026-09-04"`

  - `"advisor-tool-2026-03-01"`

  - `"managed-agents-2026-04-01"`

  - `"dreaming-2026-04-21"`

  - `"thinking-token-count-2026-05-13"`

  - `"server-side-fallback-2026-06-01"`

  - `"server-side-fallback-2026-07-01"`

  - `"fallback-credit-2026-06-01"`

  - `"fallback-credit-2026-07-01"`

  - `"agent-memory-2026-07-22"`

  - `"mid-conversation-tool-changes-2026-07-01"`

  - `"compact-2026-01-12"`

  - `"computer-use-2025-11-24"`

  - `"mcp-tunnels-2026-06-22"`

  - `"structured-outputs-2025-11-13"`

  - `"task-budgets-2026-03-13"`

  - `"thinking-display-updates-2026-08-18"`

  - `"mid-conversation-output-config-2026-07-01"`

  - `"thinking-binding-controls-2026-08-01"`

  - `"mid-conversation-system-clear-at-2026-08-21"`

  - `"compact-2026-09-04"`

  - `"inline-tools-2026-09-15"`

  - `"mcp-client-2026-09-15"`

  - `"ce-plugins-2026-09-01"`

  - `"spend-limit-reads-2026-09-26"`

  - `"telemetry-destinations-2026-08-11"`

  - `"webhooks-2026-10-07"`

  - `"admin-user-sign-out-2026-10-08"`

  - `"message-threads-2026-08-12"`

  - `"analytics-usage-cost-2026-08-24"`

  - `"experimental-claude-tag-2026-10-21"`

  - `"admin-ip-allowlist-2026-10-22"`

  - `"ce-claude-code-managed-settings-2026-10-06"`

  - `"ce-connectors-2026-09-16"`

  - `"ce-project-tags-2026-10-09"`

  - `"efs-2026-10-01"`

  - `"google-managed-data-controls-2026-09-01"`

  - `"mcp-client-2026-11-21"`

  - `"platform-efs-attestation-2026-11-05"`

  - `"resumption-2026-10-08"`

  - `"thinking-display-titles-2026-12-01"`

  - `"user-profiles-billing-2026-10-01"`

#### Returns

- `data: array of BetaManagedAgentsBedrockAgentListItem`

  List of agents.

  - `type: "agent"`

  - `id: string`

    Unique identifier of the agent.

    pattern: ^agent_(local_)?01[1-9A-HJ-NP-Za-km-z]{22}$

  - `archived_at: string or null`

    When the agent was archived. Null if not archived.

    format: date-time

  - `created_at: string`

    When version 1 was created. The same on every version.

    format: date-time

  - `model: BetaManagedAgentsBedrockAgentListItemModel`

    Model the agent uses. A list returns only the model's `id`.

    - `id: BetaManagedAgentsModel`

      The model that will power your agent.

      See [models](https://docs.anthropic.com/en/docs/models-overview) for additional details and options.

      - `"claude-opus-5-6"`

        Powerful intelligence for coding, knowledge work, and long-running agents

      - `"claude-sonnet-5-6"`

        Efficient model for coding and agents

      - `"claude-fable-5-2"`

        Built for the most ambitious work in coding, enterprise workflows, and the sciences

      - `"claude-haiku-5-5"`

        Fastest model for high-volume, real-time tasks

      - `"claude-sonnet-5-5"`

        Efficient model for coding and agents

      - `"claude-opus-5-5"`

        Powerful intelligence for coding, knowledge work, and long-running agents

      - `"claude-fable-5-1"`

        Frontier intelligence for ambitious tasks across coding, scientific discovery, and enterprise workflows

      - `"claude-sonnet-5"`

        Efficient model for coding and agents

      - `"claude-fable-5"`

        Next generation of intelligence for the hardest knowledge work and coding problems

      - `"claude-opus-5"`

        Powerful intelligence for long-running agents and coding

      - `"claude-opus-4-8"`

        Powerful intelligence for long-running agents and coding

      - `"claude-opus-4-7"`

        Powerful intelligence for long-running agents and coding

      - `"claude-opus-4-6"`

        Powerful intelligence for long-running agents and coding

      - `"claude-sonnet-4-6"`

        Best combination of speed and intelligence

      - `"claude-haiku-4-5"`

      - `"claude-haiku-4-5-20251001"`

      - `"claude-opus-4-5"`

        **Deprecated**: Will reach end-of-life on January 22, 2027. Please migrate to claude-opus-5-5. Visit https://docs.anthropic.com/en/docs/resources/model-deprecations for more information.

        Powerful intelligence for long-running agents and coding

      - `"claude-opus-4-5-20251101"`

        **Deprecated**: Will reach end-of-life on January 22, 2027. Please migrate to claude-opus-5-5. Visit https://docs.anthropic.com/en/docs/resources/model-deprecations for more information.

        Powerful intelligence for long-running agents and coding

      - `string`

  - `name: string`

    Human-readable name of the agent.

  - `resource_arn: string or null`

    ARN of the agent itself, not of an IAM role. It never changes. Null for an agent that was created without one.

    maxLength: 512

  - `updated_at: string`

    When this version was written.

    format: date-time

  - `version: number`

    The version of the agent that this item shows. In the list of agents, it is the agent's current version. In the list of an agent's versions, each item shows a different version. Starts at 1 and increments when an update changes the agent.

    format: int32

- `next_page: optional string or null`

  Opaque cursor for the next page. Null or omitted when there are no more results.

  pattern: ^page_[A-Za-z0-9_-]+$

#### Example

```bash
curl https://bedrock.$AWS_REGION.amazonaws.com/anthropic/v1/agents \
    -H 'anthropic-version: 2026-10-21' \
    -H 'anthropic-beta: managed-agents-2026-04-01' \
    --aws-sigv4 "aws:amz:$AWS_REGION:bedrock" \
    --user "$AWS_ACCESS_KEY_ID:$AWS_SECRET_ACCESS_KEY" \
    -H "x-amz-security-token: $AWS_SESSION_TOKEN"
```

##### Response (200)

```json
{
  "data": [
    {
      "id": "agent_011CZkYpogX7uDKUyvBTophP",
      "archived_at": null,
      "created_at": "2026-03-15T10:00:00Z",
      "model": {
        "id": "us.anthropic.claude-sonnet-5-5"
      },
      "name": "My First Agent",
      "resource_arn": null,
      "type": "agent",
      "updated_at": "2026-03-15T10:00:00Z",
      "version": 1
    }
  ],
  "next_page": "page_N"
}
```

### Get Agent

**GET** `/anthropic/v1/agents/{agent_id}`

Get Agent

#### Path parameters

- `agent_id: string`

  Unique identifier of the agent to retrieve.

#### Query parameters

- `version: optional number`

  Agent version. Omit for the most recent version. Must be at least 1 if specified.

  format: int32

#### Headers

- `"anthropic-version": optional string`

  The version of the Claude API you want to use.

  Read more about versioning and our version history [here](https://platform.claude.com/docs/en/api/versioning?sdk=http).

- `"anthropic-beta": optional array of AnthropicBeta`

  This endpoint is in beta: requests must send `managed-agents-2026-04-01` in this header.

  - `string`

  - `"computer-use-2024-10-22"`

  - `"computer-use-2025-01-24"`

  - `"output-128k-2025-02-19"`

  - `"mcp-client-2025-04-04"`

  - `"mcp-client-2025-11-20"`

  - `"dev-full-thinking-2025-05-14"`

  - `"interleaved-thinking-2025-05-14"`

  - `"code-execution-2025-05-22"`

  - `"context-1m-2025-08-07"`

  - `"context-management-2025-06-27"`

  - `"model-context-window-exceeded-2025-08-26"`

  - `"fast-mode-2026-02-01"`

  - `"output-300k-2026-03-24"`

  - `"user-profiles-2026-03-24"`

  - `"user-profiles-2026-08-18"`

  - `"user-profiles-2026-09-04"`

  - `"advisor-tool-2026-03-01"`

  - `"managed-agents-2026-04-01"`

  - `"dreaming-2026-04-21"`

  - `"thinking-token-count-2026-05-13"`

  - `"server-side-fallback-2026-06-01"`

  - `"server-side-fallback-2026-07-01"`

  - `"fallback-credit-2026-06-01"`

  - `"fallback-credit-2026-07-01"`

  - `"agent-memory-2026-07-22"`

  - `"mid-conversation-tool-changes-2026-07-01"`

  - `"compact-2026-01-12"`

  - `"computer-use-2025-11-24"`

  - `"mcp-tunnels-2026-06-22"`

  - `"structured-outputs-2025-11-13"`

  - `"task-budgets-2026-03-13"`

  - `"thinking-display-updates-2026-08-18"`

  - `"mid-conversation-output-config-2026-07-01"`

  - `"thinking-binding-controls-2026-08-01"`

  - `"mid-conversation-system-clear-at-2026-08-21"`

  - `"compact-2026-09-04"`

  - `"inline-tools-2026-09-15"`

  - `"mcp-client-2026-09-15"`

  - `"ce-plugins-2026-09-01"`

  - `"spend-limit-reads-2026-09-26"`

  - `"telemetry-destinations-2026-08-11"`

  - `"webhooks-2026-10-07"`

  - `"admin-user-sign-out-2026-10-08"`

  - `"message-threads-2026-08-12"`

  - `"analytics-usage-cost-2026-08-24"`

  - `"experimental-claude-tag-2026-10-21"`

  - `"admin-ip-allowlist-2026-10-22"`

  - `"ce-claude-code-managed-settings-2026-10-06"`

  - `"ce-connectors-2026-09-16"`

  - `"ce-project-tags-2026-10-09"`

  - `"efs-2026-10-01"`

  - `"google-managed-data-controls-2026-09-01"`

  - `"mcp-client-2026-11-21"`

  - `"platform-efs-attestation-2026-11-05"`

  - `"resumption-2026-10-08"`

  - `"thinking-display-titles-2026-12-01"`

  - `"user-profiles-billing-2026-10-01"`

#### Returns

- `BetaManagedAgentsBedrockAgent object`

  A Managed Agents `agent` on Amazon Bedrock.

  - `type: "agent"`

  - `id: string`

    Unique identifier of the agent.

    pattern: ^agent_(local_)?01[1-9A-HJ-NP-Za-km-z]{22}$

  - `archived_at: string or null`

    When the agent was archived. Null if not archived.

    format: date-time

  - `created_at: string`

    When version 1 was created. The same on every version.

    format: date-time

  - `created_by: BetaManagedAgentsCallerIdentity or null`

    The caller that created the agent. The same on every version. Null when no creator was recorded.

    - `BetaManagedAgentsPersonActor object`

      A person who signed in through an identity provider.

      - `type: "person_actor"`

      - `issuer: string`

        The person's identity provider.

        maxLength: 512

      - `subject: string`

        The person's subject at that identity provider.

        maxLength: 1024

    - `BetaManagedAgentsRoleActor object`

      An IAM role.

      - `type: "role_actor"`

      - `arn: string`

        The IAM role's ARN.

        maxLength: 768

      - `role_id: string`

        The IAM role's unique ID.

        maxLength: 128

    - `BetaManagedAgentsIAMUserActor object`

      An IAM user.

      - `type: "iam_user_actor"`

      - `arn: string`

        The IAM user's ARN at the time of the request. Renaming the user changes its ARN and not its ID.

        maxLength: 768

      - `iam_user_id: string`

        The IAM user's unique ID.

        maxLength: 128

    - `BetaManagedAgentsRootUserActor object`

      The root user of an AWS account.

      - `type: "root_user_actor"`

      - `arn: string`

        The root user's ARN.

        maxLength: 768

  - `description: string or null`

    Description of what the agent does. Null until set.

  - `mcp_servers: array of BetaManagedAgentsGatewayMCPServer`

    MCP servers the agent connects to.

    - `BetaManagedAgentsAWSAgentCoreGatewayMCPServer object`

      MCP server connection through an Amazon Bedrock AgentCore gateway as returned in API responses.

      - `type: "aws_agentcore_gateway"`

      - `gateway_arn: string`

        ARN of the gateway.

      - `name: string`

        Unique name of this server, referenced by mcp_toolset configurations.

  - `metadata: map[string]`

    Arbitrary key-value metadata.

  - `model: BetaManagedAgentsModelConfig`

    Model the agent uses.

    - `id: BetaManagedAgentsModel`

      The model that will power your agent.

      See [models](https://docs.anthropic.com/en/docs/models-overview) for additional details and options.

      - `"claude-opus-5-6"`

        Powerful intelligence for coding, knowledge work, and long-running agents

      - `"claude-sonnet-5-6"`

        Efficient model for coding and agents

      - `"claude-fable-5-2"`

        Built for the most ambitious work in coding, enterprise workflows, and the sciences

      - `"claude-haiku-5-5"`

        Fastest model for high-volume, real-time tasks

      - `"claude-sonnet-5-5"`

        Efficient model for coding and agents

      - `"claude-opus-5-5"`

        Powerful intelligence for coding, knowledge work, and long-running agents

      - `"claude-fable-5-1"`

        Frontier intelligence for ambitious tasks across coding, scientific discovery, and enterprise workflows

      - `"claude-sonnet-5"`

        Efficient model for coding and agents

      - `"claude-fable-5"`

        Next generation of intelligence for the hardest knowledge work and coding problems

      - `"claude-opus-5"`

        Powerful intelligence for long-running agents and coding

      - `"claude-opus-4-8"`

        Powerful intelligence for long-running agents and coding

      - `"claude-opus-4-7"`

        Powerful intelligence for long-running agents and coding

      - `"claude-opus-4-6"`

        Powerful intelligence for long-running agents and coding

      - `"claude-sonnet-4-6"`

        Best combination of speed and intelligence

      - `"claude-haiku-4-5"`

      - `"claude-haiku-4-5-20251001"`

      - `"claude-opus-4-5"`

        **Deprecated**: Will reach end-of-life on January 22, 2027. Please migrate to claude-opus-5-5. Visit https://docs.anthropic.com/en/docs/resources/model-deprecations for more information.

        Powerful intelligence for long-running agents and coding

      - `"claude-opus-4-5-20251101"`

        **Deprecated**: Will reach end-of-life on January 22, 2027. Please migrate to claude-opus-5-5. Visit https://docs.anthropic.com/en/docs/resources/model-deprecations for more information.

        Powerful intelligence for long-running agents and coding

      - `string`

    - `effort: optional BetaManagedAgentsEffortLow or BetaManagedAgentsEffortMedium or BetaManagedAgentsEffortHigh or 2 more`

      How hard Claude works on each inference call. One of `low`, `medium`, `high`, `xhigh`, `max`. Always present; resolved to the per-model default at save time when not supplied.

      - `BetaManagedAgentsEffortLow object`

        Low effort. Favors latency over reasoning depth.

        - `type: "low"`

      - `BetaManagedAgentsEffortMedium object`

        Medium effort. Balances latency and reasoning depth.

        - `type: "medium"`

      - `BetaManagedAgentsEffortHigh object`

        High effort. Favors reasoning depth.

        - `type: "high"`

      - `BetaManagedAgentsEffortXHigh object`

        Extra-high effort. Not all models accept this level.

        - `type: "xhigh"`

      - `BetaManagedAgentsEffortMax object`

        Maximum effort. Favors reasoning depth over latency.

        - `type: "max"`

    - `inference_geo: optional string`

      Geographic region for model inference. When unset, requests fall through to the workspace's default_inference_geo.

    - `speed: optional "standard" or "fast"`

      Inference speed mode. `fast` provides significantly faster output token generation at premium pricing. Defaults to `standard`. Not all models support `fast`; invalid combinations are rejected at create time.

      - `"standard"`

      - `"fast"`

  - `multiagent: BetaManagedAgentsBedrockMultiagent or null`

    Multiagent orchestration configuration. Null when the agent is single-threaded.

    - `BetaManagedAgentsBedrockMultiagentCoordinator object`

      Resolved coordinator topology with a concrete agent roster.

      - `type: "coordinator"`

      - `agents: array of BetaManagedAgentsBedrockMultiagentRosterEntry`

        Agents the coordinator may spawn as session threads, each resolved to a specific version.

        - `BetaManagedAgentsAgentReference object`

          A resolved agent reference with a concrete version.

          - `type: "agent"`

          - `id: string`

          - `version: number`

            format: int32

  - `name: string`

    Human-readable name of the agent.

  - `resource_arn: string or null`

    ARN of the agent itself, not of an IAM role. It never changes. Null for an agent that was created without one.

    maxLength: 512

  - `skills: array of BetaManagedAgentsSandboxSkill`

    Folders of skills available to the agent.

    - `BetaManagedAgentsSandboxPathSkill object`

      A folder in the session's sandbox that contains skills, as returned in API responses.

      - `type: "sandbox_path"`

      - `path: string`

        Absolute path of the folder.

    - `BetaManagedAgentsS3MountSkill object`

      An S3 folder that contains skills, as returned in API responses.

      - `type: "s3_mount"`

      - `mount_path: string`

        Where the folder is mounted in the sandbox.

      - `region: string`

        AWS Region of the bucket.

      - `s3_uri: string`

        The S3 folder, with exactly one trailing `/`. `{session_id}` is returned as written.

  - `system: string or null`

    System prompt. Null until set.

  - `tools: array of BetaManagedAgentsBedrockAgentTool`

    Tool configurations available to the agent, with every default filled in.

    - `BetaManagedAgentsAgentToolset20260401 object`

      - `type: "agent_toolset_20260401"`

      - `configs: array of BetaManagedAgentsAgentToolConfig`

        - `BetaManagedAgentsBashToolConfig object`

          Configuration for the bash tool.

          - `type: "bash"`

          - `enabled: boolean`

          - `name: "bash"`

          - `permission_policy: BetaManagedAgentsAlwaysAllowPolicy or BetaManagedAgentsAlwaysAskPolicy or BetaManagedAgentsAutoPolicy`

            Permission policy for tool execution.

            - `BetaManagedAgentsAlwaysAllowPolicy object`

              Tool calls are automatically approved without user confirmation.

              - `type: "always_allow"`

            - `BetaManagedAgentsAlwaysAskPolicy object`

              Tool calls require user confirmation before execution.

              - `type: "always_ask"`

            - `BetaManagedAgentsAutoPolicy object`

              The server decides each tool call individually: it judges, from the tool, its input, and the session content so far, whether the call is safe to execute or high-risk, and evaluates it to allow when judged safe and to deny when judged high-risk. A call the server cannot reach a judgement on evaluates to ask, or for some causes to deny, for example when the organization is out of credits or has reached a spend limit.

              - `type: "auto"`

        - `BetaManagedAgentsEditToolConfig object`

          Configuration for the edit tool.

          - `type: "edit"`

          - `enabled: boolean`

          - `name: "edit"`

          - `permission_policy: BetaManagedAgentsAlwaysAllowPolicy or BetaManagedAgentsAlwaysAskPolicy or BetaManagedAgentsAutoPolicy`

            Permission policy for tool execution.

            - `BetaManagedAgentsAlwaysAllowPolicy object`

              Tool calls are automatically approved without user confirmation.

            - `BetaManagedAgentsAlwaysAskPolicy object`

              Tool calls require user confirmation before execution.

            - `BetaManagedAgentsAutoPolicy object`

              The server decides each tool call individually: it judges, from the tool, its input, and the session content so far, whether the call is safe to execute or high-risk, and evaluates it to allow when judged safe and to deny when judged high-risk. A call the server cannot reach a judgement on evaluates to ask, or for some causes to deny, for example when the organization is out of credits or has reached a spend limit.

        - `BetaManagedAgentsReadToolConfig object`

          Configuration for the read tool.

          - `type: "read"`

          - `enabled: boolean`

          - `name: "read"`

          - `permission_policy: BetaManagedAgentsAlwaysAllowPolicy or BetaManagedAgentsAlwaysAskPolicy or BetaManagedAgentsAutoPolicy`

            Permission policy for tool execution.

            - `BetaManagedAgentsAlwaysAllowPolicy object`

              Tool calls are automatically approved without user confirmation.

            - `BetaManagedAgentsAlwaysAskPolicy object`

              Tool calls require user confirmation before execution.

            - `BetaManagedAgentsAutoPolicy object`

              The server decides each tool call individually: it judges, from the tool, its input, and the session content so far, whether the call is safe to execute or high-risk, and evaluates it to allow when judged safe and to deny when judged high-risk. A call the server cannot reach a judgement on evaluates to ask, or for some causes to deny, for example when the organization is out of credits or has reached a spend limit.

        - `BetaManagedAgentsWriteToolConfig object`

          Configuration for the write tool.

          - `type: "write"`

          - `enabled: boolean`

          - `name: "write"`

          - `permission_policy: BetaManagedAgentsAlwaysAllowPolicy or BetaManagedAgentsAlwaysAskPolicy or BetaManagedAgentsAutoPolicy`

            Permission policy for tool execution.

            - `BetaManagedAgentsAlwaysAllowPolicy object`

              Tool calls are automatically approved without user confirmation.

            - `BetaManagedAgentsAlwaysAskPolicy object`

              Tool calls require user confirmation before execution.

            - `BetaManagedAgentsAutoPolicy object`

              The server decides each tool call individually: it judges, from the tool, its input, and the session content so far, whether the call is safe to execute or high-risk, and evaluates it to allow when judged safe and to deny when judged high-risk. A call the server cannot reach a judgement on evaluates to ask, or for some causes to deny, for example when the organization is out of credits or has reached a spend limit.

        - `BetaManagedAgentsGlobToolConfig object`

          Configuration for the glob tool.

          - `type: "glob"`

          - `enabled: boolean`

          - `name: "glob"`

          - `permission_policy: BetaManagedAgentsAlwaysAllowPolicy or BetaManagedAgentsAlwaysAskPolicy or BetaManagedAgentsAutoPolicy`

            Permission policy for tool execution.

            - `BetaManagedAgentsAlwaysAllowPolicy object`

              Tool calls are automatically approved without user confirmation.

            - `BetaManagedAgentsAlwaysAskPolicy object`

              Tool calls require user confirmation before execution.

            - `BetaManagedAgentsAutoPolicy object`

              The server decides each tool call individually: it judges, from the tool, its input, and the session content so far, whether the call is safe to execute or high-risk, and evaluates it to allow when judged safe and to deny when judged high-risk. A call the server cannot reach a judgement on evaluates to ask, or for some causes to deny, for example when the organization is out of credits or has reached a spend limit.

        - `BetaManagedAgentsGrepToolConfig object`

          Configuration for the grep tool.

          - `type: "grep"`

          - `enabled: boolean`

          - `name: "grep"`

          - `permission_policy: BetaManagedAgentsAlwaysAllowPolicy or BetaManagedAgentsAlwaysAskPolicy or BetaManagedAgentsAutoPolicy`

            Permission policy for tool execution.

            - `BetaManagedAgentsAlwaysAllowPolicy object`

              Tool calls are automatically approved without user confirmation.

            - `BetaManagedAgentsAlwaysAskPolicy object`

              Tool calls require user confirmation before execution.

            - `BetaManagedAgentsAutoPolicy object`

              The server decides each tool call individually: it judges, from the tool, its input, and the session content so far, whether the call is safe to execute or high-risk, and evaluates it to allow when judged safe and to deny when judged high-risk. A call the server cannot reach a judgement on evaluates to ask, or for some causes to deny, for example when the organization is out of credits or has reached a spend limit.

        - `BetaManagedAgentsWebFetchToolConfig object`

          Configuration for the web_fetch tool.

          - `type: "web_fetch"`

          - `enabled: boolean`

          - `name: "web_fetch"`

          - `permission_policy: BetaManagedAgentsAlwaysAllowPolicy or BetaManagedAgentsAlwaysAskPolicy or BetaManagedAgentsAutoPolicy`

            Permission policy for tool execution.

            - `BetaManagedAgentsAlwaysAllowPolicy object`

              Tool calls are automatically approved without user confirmation.

            - `BetaManagedAgentsAlwaysAskPolicy object`

              Tool calls require user confirmation before execution.

            - `BetaManagedAgentsAutoPolicy object`

              The server decides each tool call individually: it judges, from the tool, its input, and the session content so far, whether the call is safe to execute or high-risk, and evaluates it to allow when judged safe and to deny when judged high-risk. A call the server cannot reach a judgement on evaluates to ask, or for some causes to deny, for example when the organization is out of credits or has reached a spend limit.

          - `url_sources: BetaManagedAgentsWebFetchURLSources or null`

            Which sources contribute URLs the tool may fetch, always in the object form. Null when not set, which allows every source.

            - `client_tool_results: BetaManagedAgentsWebFetchURLSourceToolFilter or null`

              Which custom tools' results contribute URLs that may be fetched. Null when not set, which allows every custom tool's results.

              - `BetaManagedAgentsWebFetchURLSourceAll object`

                Every URL from this source may be fetched. This is the default.

                - `type: "all"`

              - `BetaManagedAgentsWebFetchURLSourceNone object`

                This source contributes no URLs that may be fetched.

                - `type: "none"`

              - `BetaManagedAgentsWebFetchURLSourceOnly object`

                Only the named tools' results contribute URLs that may be fetched.

                - `type: "only"`

                - `tools: array of BetaManagedAgentsWebFetchURLSourceToolReference`

                  The tools whose results contribute. Between 1 and 128 entries, each with a different name. An empty list is rejected; use "none" to allow no tool's results.

                  - `type: "tool_reference"`

                    Must be "tool_reference".

                  - `name: string`

                    Name of the tool. Compared exactly, so upper and lower case letters are different.

                    minLength: 1, maxLength: 128

              - `BetaManagedAgentsWebFetchURLSourceExcept object`

                Every tool's results contribute URLs that may be fetched, except the named tools' results.

                - `type: "except"`

                - `tools: array of BetaManagedAgentsWebFetchURLSourceToolReference`

                  The tools whose results do not contribute. Between 1 and 128 entries, each with a different name. An empty list is rejected; use "all" to leave out no tool's results.

                  - `type: "tool_reference"`

                    Must be "tool_reference".

                  - `name: string`

                    Name of the tool. Compared exactly, so upper and lower case letters are different.

                    minLength: 1, maxLength: 128

            - `server_tool_results: BetaManagedAgentsWebFetchURLSourceToolFilter or null`

              Which of the web_search and web_fetch tools' results contribute URLs that may be fetched. Null when not set, which allows both.

            - `user_input: BetaManagedAgentsWebFetchURLSourceUserInput or null`

              Whether URLs in the text of user messages may be fetched. Null when not set, which allows them.

              - `BetaManagedAgentsWebFetchURLSourceAll object`

                Every URL from this source may be fetched. This is the default.

              - `BetaManagedAgentsWebFetchURLSourceNone object`

                This source contributes no URLs that may be fetched.

          - `allowed_domains: optional array of string`

          - `blocked_domains: optional array of string`

          - `max_content_tokens: optional number or null`

            format: int32

        - `BetaManagedAgentsWebSearchToolConfig object`

          Configuration for the web_search tool.

          - `type: "web_search"`

          - `enabled: boolean`

          - `name: "web_search"`

          - `permission_policy: BetaManagedAgentsAlwaysAllowPolicy or BetaManagedAgentsAlwaysAskPolicy or BetaManagedAgentsAutoPolicy`

            Permission policy for tool execution.

            - `BetaManagedAgentsAlwaysAllowPolicy object`

              Tool calls are automatically approved without user confirmation.

            - `BetaManagedAgentsAlwaysAskPolicy object`

              Tool calls require user confirmation before execution.

            - `BetaManagedAgentsAutoPolicy object`

              The server decides each tool call individually: it judges, from the tool, its input, and the session content so far, whether the call is safe to execute or high-risk, and evaluates it to allow when judged safe and to deny when judged high-risk. A call the server cannot reach a judgement on evaluates to ask, or for some causes to deny, for example when the organization is out of credits or has reached a spend limit.

          - `allowed_domains: optional array of string`

          - `blocked_domains: optional array of string`

          - `user_location: optional BetaManagedAgentsUserLocation or null`

            Approximate user location for search result localization.

            - `type: "approximate"`

              Location precision. Only "approximate" is supported.

            - `city: optional string or null`

              City name.

              minLength: 1, maxLength: 255

            - `country: optional string or null`

              Two-letter ISO 3166-1 country code, uppercase.

              pattern: ^[A-Z]{2}$

            - `region: optional string or null`

              Region or state name.

              minLength: 1, maxLength: 255

            - `timezone: optional string or null`

              IANA timezone identifier, e.g. "America/Los_Angeles".

              minLength: 1, maxLength: 255

      - `default_config: BetaManagedAgentsAgentToolsetDefaultConfig`

        Resolved default configuration for agent tools.

        - `enabled: boolean`

        - `permission_policy: BetaManagedAgentsAlwaysAllowPolicy or BetaManagedAgentsAlwaysAskPolicy or BetaManagedAgentsAutoPolicy`

          Permission policy for tool execution.

          - `BetaManagedAgentsAlwaysAllowPolicy object`

            Tool calls are automatically approved without user confirmation.

          - `BetaManagedAgentsAlwaysAskPolicy object`

            Tool calls require user confirmation before execution.

          - `BetaManagedAgentsAutoPolicy object`

            The server decides each tool call individually: it judges, from the tool, its input, and the session content so far, whether the call is safe to execute or high-risk, and evaluates it to allow when judged safe and to deny when judged high-risk. A call the server cannot reach a judgement on evaluates to ask, or for some causes to deny, for example when the organization is out of credits or has reached a spend limit.

    - `BetaManagedAgentsMCPToolset object`

      - `type: "mcp_toolset"`

      - `configs: array of BetaManagedAgentsMCPToolConfig`

        - `enabled: boolean`

        - `name: string`

        - `permission_policy: BetaManagedAgentsAlwaysAllowPolicy or BetaManagedAgentsAlwaysAskPolicy or BetaManagedAgentsAutoPolicy`

          Permission policy for tool execution.

          - `BetaManagedAgentsAlwaysAllowPolicy object`

            Tool calls are automatically approved without user confirmation.

          - `BetaManagedAgentsAlwaysAskPolicy object`

            Tool calls require user confirmation before execution.

          - `BetaManagedAgentsAutoPolicy object`

            The server decides each tool call individually: it judges, from the tool, its input, and the session content so far, whether the call is safe to execute or high-risk, and evaluates it to allow when judged safe and to deny when judged high-risk. A call the server cannot reach a judgement on evaluates to ask, or for some causes to deny, for example when the organization is out of credits or has reached a spend limit.

      - `default_config: BetaManagedAgentsMCPToolsetDefaultConfig`

        Resolved default configuration for all tools from an MCP server.

        - `enabled: boolean`

        - `permission_policy: BetaManagedAgentsAlwaysAllowPolicy or BetaManagedAgentsAlwaysAskPolicy or BetaManagedAgentsAutoPolicy`

          Permission policy for tool execution.

          - `BetaManagedAgentsAlwaysAllowPolicy object`

            Tool calls are automatically approved without user confirmation.

          - `BetaManagedAgentsAlwaysAskPolicy object`

            Tool calls require user confirmation before execution.

          - `BetaManagedAgentsAutoPolicy object`

            The server decides each tool call individually: it judges, from the tool, its input, and the session content so far, whether the call is safe to execute or high-risk, and evaluates it to allow when judged safe and to deny when judged high-risk. A call the server cannot reach a judgement on evaluates to ask, or for some causes to deny, for example when the organization is out of credits or has reached a spend limit.

      - `mcp_server_name: string`

    - `BetaManagedAgentsCustomTool object`

      A custom tool as returned in API responses.

      - `type: "custom"`

      - `description: string`

      - `input_schema: BetaManagedAgentsCustomToolInputSchema`

        JSON Schema for custom tool input parameters.

        - `type: "object"`

        - `properties: optional map[unknown] or null`

        - `required: optional array of string or null`

      - `name: string`

      - `permission_policy: optional BetaManagedAgentsAlwaysAllowPolicy or BetaManagedAgentsAlwaysAskPolicy or BetaManagedAgentsAutoPolicy`

        Permission policy for this tool. Can be absent when none was set, which means always_allow.

        - `BetaManagedAgentsAlwaysAllowPolicy object`

          Tool calls are automatically approved without user confirmation.

        - `BetaManagedAgentsAlwaysAskPolicy object`

          Tool calls require user confirmation before execution.

        - `BetaManagedAgentsAutoPolicy object`

          The server decides each tool call individually: it judges, from the tool, its input, and the session content so far, whether the call is safe to execute or high-risk, and evaluates it to allow when judged safe and to deny when judged high-risk. A call the server cannot reach a judgement on evaluates to ask, or for some causes to deny, for example when the organization is out of credits or has reached a spend limit.

    - `BetaManagedAgentsMemoryToolset20261030 object`

      The memory toolset of an agent, with every default filled in.

      - `type: "memory_toolset_20261030"`

      - `configs: array of BetaManagedAgentsMemoryToolConfig`

        The entries the request sent, in its order. Empty if it sent none.

        - `type: BetaManagedAgentsMemoryToolName`

          The same value as `name`.

          - `"memory_list"`

          - `"memory_read"`

          - `"memory_search"`

          - `"memory_write"`

          - `"memory_str_replace"`

          - `"memory_append"`

          - `"memory_delete"`

        - `enabled: boolean`

        - `name: BetaManagedAgentsMemoryToolName`

          Memory tool identifier. `memory_list`, `memory_read` and `memory_search` read. `memory_write`, `memory_str_replace`, `memory_append` and `memory_delete` write.

        - `permission_policy: BetaManagedAgentsAlwaysAllowPolicy or BetaManagedAgentsAlwaysAskPolicy or BetaManagedAgentsAutoPolicy`

          Permission policy for tool execution.

          - `BetaManagedAgentsAlwaysAllowPolicy object`

            Tool calls are automatically approved without user confirmation.

          - `BetaManagedAgentsAlwaysAskPolicy object`

            Tool calls require user confirmation before execution.

          - `BetaManagedAgentsAutoPolicy object`

            The server decides each tool call individually: it judges, from the tool, its input, and the session content so far, whether the call is safe to execute or high-risk, and evaluates it to allow when judged safe and to deny when judged high-risk. A call the server cannot reach a judgement on evaluates to ask, or for some causes to deny, for example when the organization is out of credits or has reached a spend limit.

      - `default_config: BetaManagedAgentsAgentToolsetDefaultConfig`

        Resolved default configuration for agent tools.

  - `updated_at: string`

    When this version was written.

    format: date-time

  - `version: number`

    The agent's current version. Starts at 1 and increments when an update changes the agent.

    format: int32

  - `execution_identity: optional BetaManagedAgentsBedrockExecutionIdentity or null`

    The IAM role that a session of this agent can take when its create-session request names no role (see the text of `execution_identity` on create session), as an object: `{"type": "aws_role", "role_arn": "<role ARN>"}`. This field does not limit the roles of the agent's sessions: a create-session request can name another role. It is not the execution role of the session's sandbox. This field is null only for an agent that was stored with no role, which no request can create.

    - `BetaManagedAgentsAWSRoleExecutionIdentity object`

      An AWS IAM role principal as returned in API responses.

      - `type: "aws_role"`

      - `role_arn: string`

        The IAM role's ARN.

#### Example

```bash
curl https://bedrock.$AWS_REGION.amazonaws.com/anthropic/v1/agents/$AGENT_ID \
    -H 'anthropic-version: 2026-10-21' \
    -H 'anthropic-beta: managed-agents-2026-04-01' \
    --aws-sigv4 "aws:amz:$AWS_REGION:bedrock" \
    --user "$AWS_ACCESS_KEY_ID:$AWS_SECRET_ACCESS_KEY" \
    -H "x-amz-security-token: $AWS_SESSION_TOKEN"
```

##### Response (200)

```json
{
  "id": "agent_011CZkYpogX7uDKUyvBTophP",
  "archived_at": null,
  "created_at": "2026-03-15T10:00:00Z",
  "created_by": {
    "arn": "arn:aws:iam::111122223333:role/ExampleRole",
    "role_id": "AROAEXAMPLEID",
    "type": "role_actor"
  },
  "description": "A general-purpose starter agent.",
  "mcp_servers": [
    {
      "gateway_arn": "arn:aws:bedrock-agentcore:us-east-1:111122223333:gateway/example-gateway-a1b2c3d4e5",
      "name": "example-mcp",
      "type": "aws_agentcore_gateway"
    }
  ],
  "metadata": {
    "foo": "bar"
  },
  "model": {
    "id": "us.anthropic.claude-sonnet-5-5",
    "effort": {
      "type": "low"
    },
    "inference_geo": "inference_geo",
    "speed": "standard"
  },
  "multiagent": null,
  "name": "My First Agent",
  "resource_arn": null,
  "skills": [
    {
      "path": "/workspace/skills",
      "type": "sandbox_path"
    }
  ],
  "system": "You are a general-purpose agent that can research, write code, run commands, and use connected tools to complete the user's task end to end.",
  "tools": [
    {
      "configs": [],
      "default_config": {
        "enabled": true,
        "permission_policy": {
          "type": "always_ask"
        }
      },
      "type": "agent_toolset_20260401"
    },
    {
      "configs": [],
      "default_config": {
        "enabled": true,
        "permission_policy": {
          "type": "always_ask"
        }
      },
      "mcp_server_name": "example-mcp",
      "type": "mcp_toolset"
    }
  ],
  "type": "agent",
  "updated_at": "2026-03-15T10:00:00Z",
  "version": 1,
  "execution_identity": {
    "role_arn": "arn:aws:iam::111122223333:role/ExampleAgentRole",
    "type": "aws_role"
  }
}
```

### Update Agent

**POST** `/anthropic/v1/agents/{agent_id}`

Update Agent

#### Path parameters

- `agent_id: string`

  Unique identifier of the agent to update.

#### Headers

- `"anthropic-version": optional string`

  The version of the Claude API you want to use.

  Read more about versioning and our version history [here](https://platform.claude.com/docs/en/api/versioning?sdk=http).

- `"anthropic-beta": optional array of AnthropicBeta`

  This endpoint is in beta: requests must send `managed-agents-2026-04-01` in this header.

  - `string`

  - `"computer-use-2024-10-22"`

  - `"computer-use-2025-01-24"`

  - `"output-128k-2025-02-19"`

  - `"mcp-client-2025-04-04"`

  - `"mcp-client-2025-11-20"`

  - `"dev-full-thinking-2025-05-14"`

  - `"interleaved-thinking-2025-05-14"`

  - `"code-execution-2025-05-22"`

  - `"context-1m-2025-08-07"`

  - `"context-management-2025-06-27"`

  - `"model-context-window-exceeded-2025-08-26"`

  - `"fast-mode-2026-02-01"`

  - `"output-300k-2026-03-24"`

  - `"user-profiles-2026-03-24"`

  - `"user-profiles-2026-08-18"`

  - `"user-profiles-2026-09-04"`

  - `"advisor-tool-2026-03-01"`

  - `"managed-agents-2026-04-01"`

  - `"dreaming-2026-04-21"`

  - `"thinking-token-count-2026-05-13"`

  - `"server-side-fallback-2026-06-01"`

  - `"server-side-fallback-2026-07-01"`

  - `"fallback-credit-2026-06-01"`

  - `"fallback-credit-2026-07-01"`

  - `"agent-memory-2026-07-22"`

  - `"mid-conversation-tool-changes-2026-07-01"`

  - `"compact-2026-01-12"`

  - `"computer-use-2025-11-24"`

  - `"mcp-tunnels-2026-06-22"`

  - `"structured-outputs-2025-11-13"`

  - `"task-budgets-2026-03-13"`

  - `"thinking-display-updates-2026-08-18"`

  - `"mid-conversation-output-config-2026-07-01"`

  - `"thinking-binding-controls-2026-08-01"`

  - `"mid-conversation-system-clear-at-2026-08-21"`

  - `"compact-2026-09-04"`

  - `"inline-tools-2026-09-15"`

  - `"mcp-client-2026-09-15"`

  - `"ce-plugins-2026-09-01"`

  - `"spend-limit-reads-2026-09-26"`

  - `"telemetry-destinations-2026-08-11"`

  - `"webhooks-2026-10-07"`

  - `"admin-user-sign-out-2026-10-08"`

  - `"message-threads-2026-08-12"`

  - `"analytics-usage-cost-2026-08-24"`

  - `"experimental-claude-tag-2026-10-21"`

  - `"admin-ip-allowlist-2026-10-22"`

  - `"ce-claude-code-managed-settings-2026-10-06"`

  - `"ce-connectors-2026-09-16"`

  - `"ce-project-tags-2026-10-09"`

  - `"efs-2026-10-01"`

  - `"google-managed-data-controls-2026-09-01"`

  - `"mcp-client-2026-11-21"`

  - `"platform-efs-attestation-2026-11-05"`

  - `"resumption-2026-10-08"`

  - `"thinking-display-titles-2026-12-01"`

  - `"user-profiles-billing-2026-10-01"`

#### Body parameters

- `description: optional string or null`

  Description. Omit to preserve; send null to clear.

  maxLength: 2048

- `mcp_servers: optional array of BetaManagedAgentsGatewayMCPServerParams or null`

  MCP servers. Full replacement. Omit to preserve; send empty array or `null` to clear. Names must be unique. Maximum 20. Every server must be referenced by an `mcp_toolset` in the agent's resulting `tools`; unreferenced servers are rejected.

  - `BetaManagedAgentsAWSAgentCoreGatewayMCPServerParams object`

    MCP server connection through an Amazon Bedrock AgentCore gateway.

    - `type: "aws_agentcore_gateway"`

    - `gateway_arn: string`

      ARN of the gateway. Each server of an agent names a different gateway.

      minLength: 1, maxLength: 2048, pattern: ^arn:aws:bedrock-agentcore:[a-z]{2}(-[a-z]+)+-[0-9]:[0-9]{12}:gateway/([0-9a-z]-?){1,48}-[0-9a-z]{10}$

    - `name: string`

      Unique name for this server, referenced by mcp_toolset configurations. 1-255 characters.

      minLength: 1, maxLength: 255

- `metadata: optional map[string] or null`

  Changes to the metadata. Set a key to a string to add or replace it, or to null to delete it. Omit this field to keep the metadata as it is. Do not set the whole field to null. It does not clear the metadata: the service either ignores the null or fails the request with a 400 error and saves nothing. To clear the metadata, set each key to null. The stored metadata is limited to 16 keys (up to 64 characters each) with values up to 512 characters.

- `model: optional string or BetaManagedAgentsBedrockModelConfigParams`

  Model identifier. Amazon Bedrock takes an inference profile ID, such as `us.anthropic.claude-sonnet-5-5`. The prefix of the ID, such as `us.`, `eu.` or `global.`, decides where the model runs. Amazon Bedrock refuses these with a 400 error: a Claude model name (`claude-sonnet-5-5`), an ID with no geography prefix (`anthropic.claude-sonnet-5-5`) and an inference profile ARN. Send the inference profile ID as a string, or as `id` in an object. Full replacement. Omit to preserve. Cannot be cleared.

  - `string`

  - `BetaManagedAgentsBedrockModelConfigParams object`

    An object that defines additional configuration control over model use

    - `id: string`

      The inference profile ID of the model, such as `us.anthropic.claude-sonnet-5-5`.

      minLength: 1, maxLength: 256

    - `effort: optional "low" or "medium" or "high" or 2 more or BetaManagedAgentsEffortLow or BetaManagedAgentsEffortMedium or 3 more or null`

      How hard Claude works on each inference call. Accepts a bare level string (`"high"`) or `{"type": "high"}`. When omitted, the model's default level applies, if the model has one. An agent update that omits it and sends the stored model ID keeps the stored level, if the model still accepts that level.

      - `"low"`

        Low effort. Favors latency over reasoning depth.

      - `"medium"`

        Medium effort. Balances latency and reasoning depth.

      - `"high"`

        High effort. Favors reasoning depth.

      - `"xhigh"`

        Extra-high effort. Not all models accept this level.

      - `"max"`

        Maximum effort. Favors reasoning depth over latency.

      - `BetaManagedAgentsEffortLow object`

        Low effort. Favors latency over reasoning depth.

        - `type: "low"`

      - `BetaManagedAgentsEffortMedium object`

        Medium effort. Balances latency and reasoning depth.

        - `type: "medium"`

      - `BetaManagedAgentsEffortHigh object`

        High effort. Favors reasoning depth.

        - `type: "high"`

      - `BetaManagedAgentsEffortXHigh object`

        Extra-high effort. Not all models accept this level.

        - `type: "xhigh"`

      - `BetaManagedAgentsEffortMax object`

        Maximum effort. Favors reasoning depth over latency.

        - `type: "max"`

- `multiagent: optional BetaManagedAgentsBedrockMultiagentParams or null`

  Multiagent orchestration configuration. Amazon Bedrock supports only the `coordinator` type: a request with any other type fails with a 400 error. Full replacement. Omit to preserve; send null to clear.

  - `BetaManagedAgentsBedrockMultiagentCoordinatorParams object`

    A coordinator topology: the session's primary thread orchestrates work by spawning session threads, each running an agent drawn from the `agents` roster.

    - `type: "coordinator"`

    - `agents: array of BetaManagedAgentsBedrockMultiagentRosterEntryParams`

      Agents the coordinator may spawn as session threads. 1–20 entries. Each entry is an agent ID string, a versioned `{"type":"agent","id","version"}` reference, or `{"type":"self"}` to allow recursive self-invocation. Entries must reference distinct agents (after resolving `self` and string forms); at most one `self`. No two entries can name agents with the same name, in any letter case. Referenced agents must exist, must not be archived, and must not themselves have `multiagent` set (depth limit 1).

      - `string`

      - `BetaManagedAgentsAgentParams object`

        Specification for an Agent. Provide a specific `version` or use the short-form `agent="agent_id"` for the most recent version

        - `type: "agent"`

        - `id: string`

          The `agent` ID.

          minLength: 1, maxLength: 128

        - `version: optional number`

          The specific `agent` version to use. Omit to use the latest version. Must be at least 1 if specified.

          format: int32

      - `BetaManagedAgentsMultiagentSelfParams object`

        Sentinel roster entry meaning "the agent that owns this configuration". Resolved server-side to a concrete agent reference.

        - `type: "self"`

- `name: optional string`

  Human-readable name. Must be non-empty. Omit to preserve. Cannot be cleared.

  minLength: 1, maxLength: 256

- `skills: optional array of BetaManagedAgentsSandboxSkillParams or null`

  Folders of skills. Full replacement. Omit to preserve; send empty array or null to clear. Maximum 20.

  - `BetaManagedAgentsSandboxPathSkillParams object`

    A folder in the session's sandbox that contains skills. The session's agent must have the `read` tool enabled.

    - `type: "sandbox_path"`

    - `path: string`

      Absolute path of the folder. Up to 1024 printable ASCII characters, with no ".." segment and no template variable. Not `/mnt/memory` or anything under it, because sessions write there.

      minLength: 1, maxLength: 1024, pattern: ^/[\x20-\x7E]*$

  - `BetaManagedAgentsS3MountSkillParams object`

    An S3 folder that contains skills. It is mounted read-only at `mount_path` each time the session's sandbox starts. If S3 folders and files are not turned on for your account, any request that names this entry fails with a 400 error: ask your AWS contact. The session's `environment_id` must name an AgentCore Runtime on platform version V2, or an endpoint of one, and that runtime's image must be able to mount S3 folders (the Claude Managed Agents for Amazon Bedrock guide shows how to build one). Otherwise the create-session request fails with a 400 error, or every start of the sandbox fails with `s3_mount_error`. The session's agent must have the `read` tool enabled. The sandbox's execution role must be able to list and read the folder. That role is not the one in `execution_identity`.

    - `type: "s3_mount"`

    - `mount_path: string`

      Where the folder is mounted in the sandbox: a path under `/mnt/` of letters, digits, `.`, `_`, `-` and `/`, with no empty, "." or ".." segment and no trailing `/`. Up to 1024 characters, and up to 255 characters in each segment. A segment is the text between two `/`, or the text after the last `/`. Not `/mnt/workspace`, `/mnt/memory`, or anything under either.

      maxLength: 1024, pattern: ^/mnt(/[A-Za-z0-9._-]+)+$

    - `region: string`

      AWS Region of the bucket, such as `us-east-1`.

      minLength: 1, maxLength: 32, pattern: ^[a-z]{2}(-[a-z]+)+-[0-9]+$

    - `s3_uri: string`

      The S3 folder, as `s3://bucket/folder/` with one or more folder names. Up to 1024 characters, with any `{session_id}` filled in. The bucket must be a general purpose bucket. Use the bucket's name, not an access point alias. A folder name can be the template variable `{session_id}`. Send those characters as written: the service replaces them with each session's own ID when that session is created.

      maxLength: 1024, pattern: ^s3://[a-z0-9][a-z0-9.-]{1,61}[a-z0-9](/(\{session_id\}|[A-Za-z0-9][A-Za-z0-9._-]{0,254}))+/?$

- `system: optional string or null`

  System prompt. Omit to preserve; send null to clear.

  maxLength: 100000

- `tools: optional array of BetaManagedAgentsBedrockAgentToolParams or null`

  Tool configurations available to the agent. Full replacement. Omit to preserve; send empty array or null to clear. Maximum 256. `web_fetch` and `web_search` are not supported on Amazon Bedrock: a `configs` entry that names either fails with a 400 error.

  - `BetaManagedAgentsAgentToolset20260401Params object`

    Configuration for built-in agent tools. Use this to enable or disable groups of tools available to the agent.

    - `type: "agent_toolset_20260401"`

    - `configs: optional array of BetaManagedAgentsAgentToolConfigParams`

      Per-tool configuration overrides.

      - `BetaManagedAgentsBashToolConfigParams object`

        Configuration override for the bash tool.

        - `type: optional "bash"`

        - `name: "bash"`

          Must be "bash".

        - `enabled: optional boolean or null`

          Whether this tool is enabled and available to Claude. Overrides the default_config setting.

        - `permission_policy: optional BetaManagedAgentsAlwaysAllowPolicy or BetaManagedAgentsAlwaysAskPolicy or BetaManagedAgentsAutoPolicy or null`

          Permission policy for this tool. Controls whether tool calls are auto-approved or require confirmation.

          - `BetaManagedAgentsAlwaysAllowPolicy object`

            Tool calls are automatically approved without user confirmation.

            - `type: "always_allow"`

          - `BetaManagedAgentsAlwaysAskPolicy object`

            Tool calls require user confirmation before execution.

            - `type: "always_ask"`

          - `BetaManagedAgentsAutoPolicy object`

            The server decides each tool call individually: it judges, from the tool, its input, and the session content so far, whether the call is safe to execute or high-risk, and evaluates it to allow when judged safe and to deny when judged high-risk. A call the server cannot reach a judgement on evaluates to ask, or for some causes to deny, for example when the organization is out of credits or has reached a spend limit.

            - `type: "auto"`

      - `BetaManagedAgentsEditToolConfigParams object`

        Configuration override for the edit tool.

        - `type: optional "edit"`

        - `name: "edit"`

          Must be "edit".

        - `enabled: optional boolean or null`

          Whether this tool is enabled and available to Claude. Overrides the default_config setting.

        - `permission_policy: optional BetaManagedAgentsAlwaysAllowPolicy or BetaManagedAgentsAlwaysAskPolicy or BetaManagedAgentsAutoPolicy or null`

          Permission policy for this tool. Controls whether tool calls are auto-approved or require confirmation.

          - `BetaManagedAgentsAlwaysAllowPolicy object`

            Tool calls are automatically approved without user confirmation.

          - `BetaManagedAgentsAlwaysAskPolicy object`

            Tool calls require user confirmation before execution.

          - `BetaManagedAgentsAutoPolicy object`

            The server decides each tool call individually: it judges, from the tool, its input, and the session content so far, whether the call is safe to execute or high-risk, and evaluates it to allow when judged safe and to deny when judged high-risk. A call the server cannot reach a judgement on evaluates to ask, or for some causes to deny, for example when the organization is out of credits or has reached a spend limit.

      - `BetaManagedAgentsReadToolConfigParams object`

        Configuration override for the read tool.

        - `type: optional "read"`

        - `name: "read"`

          Must be "read".

        - `enabled: optional boolean or null`

          Whether this tool is enabled and available to Claude. Overrides the default_config setting.

        - `permission_policy: optional BetaManagedAgentsAlwaysAllowPolicy or BetaManagedAgentsAlwaysAskPolicy or BetaManagedAgentsAutoPolicy or null`

          Permission policy for this tool. Controls whether tool calls are auto-approved or require confirmation.

          - `BetaManagedAgentsAlwaysAllowPolicy object`

            Tool calls are automatically approved without user confirmation.

          - `BetaManagedAgentsAlwaysAskPolicy object`

            Tool calls require user confirmation before execution.

          - `BetaManagedAgentsAutoPolicy object`

            The server decides each tool call individually: it judges, from the tool, its input, and the session content so far, whether the call is safe to execute or high-risk, and evaluates it to allow when judged safe and to deny when judged high-risk. A call the server cannot reach a judgement on evaluates to ask, or for some causes to deny, for example when the organization is out of credits or has reached a spend limit.

      - `BetaManagedAgentsWriteToolConfigParams object`

        Configuration override for the write tool.

        - `type: optional "write"`

        - `name: "write"`

          Must be "write".

        - `enabled: optional boolean or null`

          Whether this tool is enabled and available to Claude. Overrides the default_config setting.

        - `permission_policy: optional BetaManagedAgentsAlwaysAllowPolicy or BetaManagedAgentsAlwaysAskPolicy or BetaManagedAgentsAutoPolicy or null`

          Permission policy for this tool. Controls whether tool calls are auto-approved or require confirmation.

          - `BetaManagedAgentsAlwaysAllowPolicy object`

            Tool calls are automatically approved without user confirmation.

          - `BetaManagedAgentsAlwaysAskPolicy object`

            Tool calls require user confirmation before execution.

          - `BetaManagedAgentsAutoPolicy object`

            The server decides each tool call individually: it judges, from the tool, its input, and the session content so far, whether the call is safe to execute or high-risk, and evaluates it to allow when judged safe and to deny when judged high-risk. A call the server cannot reach a judgement on evaluates to ask, or for some causes to deny, for example when the organization is out of credits or has reached a spend limit.

      - `BetaManagedAgentsGlobToolConfigParams object`

        Configuration override for the glob tool.

        - `type: optional "glob"`

        - `name: "glob"`

          Must be "glob".

        - `enabled: optional boolean or null`

          Whether this tool is enabled and available to Claude. Overrides the default_config setting.

        - `permission_policy: optional BetaManagedAgentsAlwaysAllowPolicy or BetaManagedAgentsAlwaysAskPolicy or BetaManagedAgentsAutoPolicy or null`

          Permission policy for this tool. Controls whether tool calls are auto-approved or require confirmation.

          - `BetaManagedAgentsAlwaysAllowPolicy object`

            Tool calls are automatically approved without user confirmation.

          - `BetaManagedAgentsAlwaysAskPolicy object`

            Tool calls require user confirmation before execution.

          - `BetaManagedAgentsAutoPolicy object`

            The server decides each tool call individually: it judges, from the tool, its input, and the session content so far, whether the call is safe to execute or high-risk, and evaluates it to allow when judged safe and to deny when judged high-risk. A call the server cannot reach a judgement on evaluates to ask, or for some causes to deny, for example when the organization is out of credits or has reached a spend limit.

      - `BetaManagedAgentsGrepToolConfigParams object`

        Configuration override for the grep tool.

        - `type: optional "grep"`

        - `name: "grep"`

          Must be "grep".

        - `enabled: optional boolean or null`

          Whether this tool is enabled and available to Claude. Overrides the default_config setting.

        - `permission_policy: optional BetaManagedAgentsAlwaysAllowPolicy or BetaManagedAgentsAlwaysAskPolicy or BetaManagedAgentsAutoPolicy or null`

          Permission policy for this tool. Controls whether tool calls are auto-approved or require confirmation.

          - `BetaManagedAgentsAlwaysAllowPolicy object`

            Tool calls are automatically approved without user confirmation.

          - `BetaManagedAgentsAlwaysAskPolicy object`

            Tool calls require user confirmation before execution.

          - `BetaManagedAgentsAutoPolicy object`

            The server decides each tool call individually: it judges, from the tool, its input, and the session content so far, whether the call is safe to execute or high-risk, and evaluates it to allow when judged safe and to deny when judged high-risk. A call the server cannot reach a judgement on evaluates to ask, or for some causes to deny, for example when the organization is out of credits or has reached a spend limit.

      - `BetaManagedAgentsWebFetchToolConfigParams object`

        Configuration override for the web_fetch tool.

        - `type: optional "web_fetch"`

        - `name: "web_fetch"`

          Must be "web_fetch".

        - `allowed_domains: optional array of string`

          Only fetch URLs whose host is one of these domains or a subdomain of one. Each entry is a plain hostname like "docs.example.com" (no scheme, port, or path). At most 64 entries; an empty list is rejected (omit the field instead). Cannot be combined with blocked_domains.

        - `blocked_domains: optional array of string`

          Never fetch URLs whose host is one of these domains or a subdomain of one. Each entry is a plain hostname like "ads.example.com" (no scheme, port, or path). At most 64 entries; an empty list is rejected (omit the field instead). Cannot be combined with allowed_domains.

        - `enabled: optional boolean or null`

          Whether this tool is enabled and available to Claude. Overrides the default_config setting.

        - `max_content_tokens: optional number or null`

          Maximum number of tokens of fetched text content to include in context per call. Does not apply to binary content such as PDFs.

          format: int32

        - `permission_policy: optional BetaManagedAgentsAlwaysAllowPolicy or BetaManagedAgentsAlwaysAskPolicy or BetaManagedAgentsAutoPolicy or null`

          Permission policy for this tool. Controls whether tool calls are auto-approved or require confirmation.

          - `BetaManagedAgentsAlwaysAllowPolicy object`

            Tool calls are automatically approved without user confirmation.

          - `BetaManagedAgentsAlwaysAskPolicy object`

            Tool calls require user confirmation before execution.

          - `BetaManagedAgentsAutoPolicy object`

            The server decides each tool call individually: it judges, from the tool, its input, and the session content so far, whether the call is safe to execute or high-risk, and evaluates it to allow when judged safe and to deny when judged high-risk. A call the server cannot reach a judgement on evaluates to ask, or for some causes to deny, for example when the organization is out of credits or has reached a spend limit.

        - `url_sources: optional BetaManagedAgentsWebFetchURLSourcesParams or null`

          Which sources contribute URLs the tool may fetch. Omit to allow every source.

          - `client_tool_results: optional BetaManagedAgentsWebFetchURLSourceToolFilterParams or null`

            Which custom tools' results contribute URLs that may be fetched: "all" (the default), "none", or an only or except list. Each name in a list must be a custom tool in the same tools array.

            - `BetaManagedAgentsWebFetchURLSourceShorthand = "all" or "none"`

              String form of a url_sources value that has no field other than its type: "all" means {"type": "all"} and "none" means {"type": "none"}.

              - `"all"`

              - `"none"`

            - `BetaManagedAgentsWebFetchURLSourceToolFilter = BetaManagedAgentsWebFetchURLSourceAll or BetaManagedAgentsWebFetchURLSourceNone or BetaManagedAgentsWebFetchURLSourceOnly or BetaManagedAgentsWebFetchURLSourceExcept`

              Which tools' results contribute URLs that may be fetched.

              - `BetaManagedAgentsWebFetchURLSourceAll object`

                Every URL from this source may be fetched. This is the default.

                - `type: "all"`

              - `BetaManagedAgentsWebFetchURLSourceNone object`

                This source contributes no URLs that may be fetched.

                - `type: "none"`

              - `BetaManagedAgentsWebFetchURLSourceOnly object`

                Only the named tools' results contribute URLs that may be fetched.

                - `type: "only"`

                - `tools: array of BetaManagedAgentsWebFetchURLSourceToolReference`

                  The tools whose results contribute. Between 1 and 128 entries, each with a different name. An empty list is rejected; use "none" to allow no tool's results.

                  - `type: "tool_reference"`

                    Must be "tool_reference".

                  - `name: string`

                    Name of the tool. Compared exactly, so upper and lower case letters are different.

                    minLength: 1, maxLength: 128

              - `BetaManagedAgentsWebFetchURLSourceExcept object`

                Every tool's results contribute URLs that may be fetched, except the named tools' results.

                - `type: "except"`

                - `tools: array of BetaManagedAgentsWebFetchURLSourceToolReference`

                  The tools whose results do not contribute. Between 1 and 128 entries, each with a different name. An empty list is rejected; use "all" to leave out no tool's results.

                  - `type: "tool_reference"`

                    Must be "tool_reference".

                  - `name: string`

                    Name of the tool. Compared exactly, so upper and lower case letters are different.

                    minLength: 1, maxLength: 128

          - `server_tool_results: optional BetaManagedAgentsWebFetchURLSourceToolFilterParams or null`

            Which of the web_search and web_fetch tools' results contribute URLs that may be fetched: "all" (the default), "none", or an only or except list. Each name in a list must be "web_search" or "web_fetch".

          - `user_input: optional BetaManagedAgentsWebFetchURLSourceUserInputParams or null`

            Whether URLs in the text of user messages may be fetched: "all" (the default) or "none".

            - `BetaManagedAgentsWebFetchURLSourceShorthand = "all" or "none"`

              String form of a url_sources value that has no field other than its type: "all" means {"type": "all"} and "none" means {"type": "none"}.

            - `BetaManagedAgentsWebFetchURLSourceUserInput = BetaManagedAgentsWebFetchURLSourceAll or BetaManagedAgentsWebFetchURLSourceNone`

              Whether URLs in the text of user messages may be fetched.

              - `BetaManagedAgentsWebFetchURLSourceAll object`

                Every URL from this source may be fetched. This is the default.

              - `BetaManagedAgentsWebFetchURLSourceNone object`

                This source contributes no URLs that may be fetched.

      - `BetaManagedAgentsWebSearchToolConfigParams object`

        Configuration override for the web_search tool.

        - `type: optional "web_search"`

        - `name: "web_search"`

          Must be "web_search".

        - `allowed_domains: optional array of string`

          Only return search results whose host is one of these domains or a subdomain of one. Each entry is a plain hostname like "docs.example.com" (no scheme or port; an optional path suffix is accepted). At most 64 entries; an empty list is rejected (omit the field instead). Cannot be combined with blocked_domains.

        - `blocked_domains: optional array of string`

          Never return search results whose host is one of these domains or a subdomain of one. Each entry is a plain hostname like "ads.example.com" (no scheme or port; an optional path suffix is accepted). At most 64 entries; an empty list is rejected (omit the field instead). Cannot be combined with allowed_domains.

        - `enabled: optional boolean or null`

          Whether this tool is enabled and available to Claude. Overrides the default_config setting.

        - `permission_policy: optional BetaManagedAgentsAlwaysAllowPolicy or BetaManagedAgentsAlwaysAskPolicy or BetaManagedAgentsAutoPolicy or null`

          Permission policy for this tool. Controls whether tool calls are auto-approved or require confirmation.

          - `BetaManagedAgentsAlwaysAllowPolicy object`

            Tool calls are automatically approved without user confirmation.

          - `BetaManagedAgentsAlwaysAskPolicy object`

            Tool calls require user confirmation before execution.

          - `BetaManagedAgentsAutoPolicy object`

            The server decides each tool call individually: it judges, from the tool, its input, and the session content so far, whether the call is safe to execute or high-risk, and evaluates it to allow when judged safe and to deny when judged high-risk. A call the server cannot reach a judgement on evaluates to ask, or for some causes to deny, for example when the organization is out of credits or has reached a spend limit.

        - `user_location: optional BetaManagedAgentsUserLocation or null`

          Approximate user location for search result localization.

          - `type: "approximate"`

            Location precision. Only "approximate" is supported.

          - `city: optional string or null`

            City name.

            minLength: 1, maxLength: 255

          - `country: optional string or null`

            Two-letter ISO 3166-1 country code, uppercase.

            pattern: ^[A-Z]{2}$

          - `region: optional string or null`

            Region or state name.

            minLength: 1, maxLength: 255

          - `timezone: optional string or null`

            IANA timezone identifier, e.g. "America/Los_Angeles".

            minLength: 1, maxLength: 255

    - `default_config: optional BetaManagedAgentsAgentToolsetDefaultConfigParams or null`

      Default configuration applied to all tools in this set.

      - `enabled: optional boolean or null`

        Whether tools are enabled and available to Claude by default. Defaults to true if not specified.

      - `permission_policy: optional BetaManagedAgentsAlwaysAllowPolicy or BetaManagedAgentsAlwaysAskPolicy or BetaManagedAgentsAutoPolicy or null`

        Default permission policy for tools. Controls whether tool calls are auto-approved or require confirmation.

        - `BetaManagedAgentsAlwaysAllowPolicy object`

          Tool calls are automatically approved without user confirmation.

        - `BetaManagedAgentsAlwaysAskPolicy object`

          Tool calls require user confirmation before execution.

        - `BetaManagedAgentsAutoPolicy object`

          The server decides each tool call individually: it judges, from the tool, its input, and the session content so far, whether the call is safe to execute or high-risk, and evaluates it to allow when judged safe and to deny when judged high-risk. A call the server cannot reach a judgement on evaluates to ask, or for some causes to deny, for example when the organization is out of credits or has reached a spend limit.

  - `BetaManagedAgentsMCPToolsetParams object`

    Configuration for tools from an MCP server defined in `mcp_servers`.

    - `type: "mcp_toolset"`

    - `mcp_server_name: string`

      Name of the MCP server. Must match a server name from the mcp_servers array. 1-255 characters.

      minLength: 1, maxLength: 255

    - `configs: optional array of BetaManagedAgentsMCPToolConfigParams`

      Per-tool configuration overrides.

      - `name: string`

        Name of the MCP tool to configure. 1-128 characters.

        minLength: 1, maxLength: 128

      - `enabled: optional boolean or null`

        Whether this tool is enabled. Overrides the `default_config` setting.

      - `permission_policy: optional BetaManagedAgentsAlwaysAllowPolicy or BetaManagedAgentsAlwaysAskPolicy or BetaManagedAgentsAutoPolicy or null`

        Permission policy for this tool. Overrides the `default_config` setting.

        - `BetaManagedAgentsAlwaysAllowPolicy object`

          Tool calls are automatically approved without user confirmation.

        - `BetaManagedAgentsAlwaysAskPolicy object`

          Tool calls require user confirmation before execution.

        - `BetaManagedAgentsAutoPolicy object`

          The server decides each tool call individually: it judges, from the tool, its input, and the session content so far, whether the call is safe to execute or high-risk, and evaluates it to allow when judged safe and to deny when judged high-risk. A call the server cannot reach a judgement on evaluates to ask, or for some causes to deny, for example when the organization is out of credits or has reached a spend limit.

    - `default_config: optional BetaManagedAgentsMCPToolsetDefaultConfigParams or null`

      Default configuration for all tools from this server.

      - `enabled: optional boolean or null`

        Whether tools are enabled by default. Defaults to true if not specified.

      - `permission_policy: optional BetaManagedAgentsAlwaysAllowPolicy or BetaManagedAgentsAlwaysAskPolicy or BetaManagedAgentsAutoPolicy or null`

        Default permission policy for tools from this server.

        - `BetaManagedAgentsAlwaysAllowPolicy object`

          Tool calls are automatically approved without user confirmation.

        - `BetaManagedAgentsAlwaysAskPolicy object`

          Tool calls require user confirmation before execution.

        - `BetaManagedAgentsAutoPolicy object`

          The server decides each tool call individually: it judges, from the tool, its input, and the session content so far, whether the call is safe to execute or high-risk, and evaluates it to allow when judged safe and to deny when judged high-risk. A call the server cannot reach a judgement on evaluates to ask, or for some causes to deny, for example when the organization is out of credits or has reached a spend limit.

  - `BetaManagedAgentsCustomToolParams object`

    A custom tool that the API client runs rather than the agent. Calls reach the client as `agent.custom_tool_use` events, and each event says what the client does next. The tool's `permission_policy` sets how the server decides each call: it allows the call (`always_allow`), asks for a `user.tool_confirmation` first (`always_ask`), or judges each call and can allow it, ask or refuse it (`auto`).

    - `type: "custom"`

    - `description: string`

      Description of what the tool does, shown to the agent to help it decide when to use the tool.

      minLength: 1

    - `input_schema: BetaManagedAgentsCustomToolInputSchema`

      JSON Schema defining the expected input parameters for the tool.

      - `type: "object"`

      - `properties: optional map[unknown] or null`

      - `required: optional array of string or null`

    - `name: string`

      Unique name for the tool. 1-128 characters; letters, digits, underscores, and hyphens.

      minLength: 1, maxLength: 128, pattern: ^[a-zA-Z0-9_-]{1,128}$

    - `permission_policy: optional BetaManagedAgentsAlwaysAllowPolicy or BetaManagedAgentsAlwaysAskPolicy or BetaManagedAgentsAutoPolicy or null`

      Permission policy for this tool, evaluated by the server for each call. The decision is in `evaluated_permission` on the call's `agent.custom_tool_use` event. On allow the client runs the tool and sends `user.custom_tool_result`. On ask the client first answers with `user.tool_confirmation` naming the event id and, if it allowed the call, runs the tool and sends `user.custom_tool_result` for the same id. On deny the client does not run the tool: the server closes the call with an error result itself, any result the client sends for that id has no effect, and the agent continues. Defaults to always_allow.

      - `BetaManagedAgentsAlwaysAllowPolicy object`

        Tool calls are automatically approved without user confirmation.

      - `BetaManagedAgentsAlwaysAskPolicy object`

        Tool calls require user confirmation before execution.

      - `BetaManagedAgentsAutoPolicy object`

        The server decides each tool call individually: it judges, from the tool, its input, and the session content so far, whether the call is safe to execute or high-risk, and evaluates it to allow when judged safe and to deny when judged high-risk. A call the server cannot reach a judgement on evaluates to ask, or for some causes to deny, for example when the organization is out of credits or has reached a spend limit.

  - `BetaManagedAgentsMemoryToolset20261030Params object`

    Gives an agent the memory tools, through which it reads and writes the memory stores attached to its session. An entry with `type` alone enables every memory tool with `always_allow`.

    A thread is offered a memory tool only if its own agent's entry enables it and the session has a `memory_store` resource. A writing tool also needs a store attached `read_write`.

    - `type: "memory_toolset_20261030"`

    - `configs: optional array of BetaManagedAgentsMemoryToolConfigParams or null`

      Per-tool configuration overrides. Null is treated as an empty array.

      - `type: optional BetaManagedAgentsMemoryToolName`

        Optional. Must equal `name`.

        - `"memory_list"`

        - `"memory_read"`

        - `"memory_search"`

        - `"memory_write"`

        - `"memory_str_replace"`

        - `"memory_append"`

        - `"memory_delete"`

      - `name: BetaManagedAgentsMemoryToolName`

        The memory tool this entry configures. At most one entry per tool.

      - `enabled: optional boolean or null`

        Whether this tool is enabled and available to Claude. Overrides the default_config setting.

      - `permission_policy: optional BetaManagedAgentsAlwaysAllowPolicy or BetaManagedAgentsAlwaysAskPolicy or BetaManagedAgentsAutoPolicy or null`

        Permission policy for this tool. Overrides the default_config setting.

        - `BetaManagedAgentsAlwaysAllowPolicy object`

          Tool calls are automatically approved without user confirmation.

        - `BetaManagedAgentsAlwaysAskPolicy object`

          Tool calls require user confirmation before execution.

        - `BetaManagedAgentsAutoPolicy object`

          The server decides each tool call individually: it judges, from the tool, its input, and the session content so far, whether the call is safe to execute or high-risk, and evaluates it to allow when judged safe and to deny when judged high-risk. A call the server cannot reach a judgement on evaluates to ask, or for some causes to deny, for example when the organization is out of credits or has reached a spend limit.

    - `default_config: optional BetaManagedAgentsAgentToolsetDefaultConfigParams or null`

      Default configuration applied to all tools in this set. Defaults: `enabled` true, `permission_policy` `always_allow`.

- `version: optional number or null`

  The agent's current version, used to prevent concurrent overwrites. Obtain this value from a create or retrieve response. Must be at least 1 if specified. When supplied, the request fails if it does not match the server's current version; omit, or send null, to apply the update unconditionally.

  format: int32

#### Returns

- `BetaManagedAgentsBedrockAgent object`

  A Managed Agents `agent` on Amazon Bedrock.

  - `type: "agent"`

  - `id: string`

    Unique identifier of the agent.

    pattern: ^agent_(local_)?01[1-9A-HJ-NP-Za-km-z]{22}$

  - `archived_at: string or null`

    When the agent was archived. Null if not archived.

    format: date-time

  - `created_at: string`

    When version 1 was created. The same on every version.

    format: date-time

  - `created_by: BetaManagedAgentsCallerIdentity or null`

    The caller that created the agent. The same on every version. Null when no creator was recorded.

    - `BetaManagedAgentsPersonActor object`

      A person who signed in through an identity provider.

      - `type: "person_actor"`

      - `issuer: string`

        The person's identity provider.

        maxLength: 512

      - `subject: string`

        The person's subject at that identity provider.

        maxLength: 1024

    - `BetaManagedAgentsRoleActor object`

      An IAM role.

      - `type: "role_actor"`

      - `arn: string`

        The IAM role's ARN.

        maxLength: 768

      - `role_id: string`

        The IAM role's unique ID.

        maxLength: 128

    - `BetaManagedAgentsIAMUserActor object`

      An IAM user.

      - `type: "iam_user_actor"`

      - `arn: string`

        The IAM user's ARN at the time of the request. Renaming the user changes its ARN and not its ID.

        maxLength: 768

      - `iam_user_id: string`

        The IAM user's unique ID.

        maxLength: 128

    - `BetaManagedAgentsRootUserActor object`

      The root user of an AWS account.

      - `type: "root_user_actor"`

      - `arn: string`

        The root user's ARN.

        maxLength: 768

  - `description: string or null`

    Description of what the agent does. Null until set.

  - `mcp_servers: array of BetaManagedAgentsGatewayMCPServer`

    MCP servers the agent connects to.

    - `BetaManagedAgentsAWSAgentCoreGatewayMCPServer object`

      MCP server connection through an Amazon Bedrock AgentCore gateway as returned in API responses.

      - `type: "aws_agentcore_gateway"`

      - `gateway_arn: string`

        ARN of the gateway.

      - `name: string`

        Unique name of this server, referenced by mcp_toolset configurations.

  - `metadata: map[string]`

    Arbitrary key-value metadata.

  - `model: BetaManagedAgentsModelConfig`

    Model the agent uses.

    - `id: BetaManagedAgentsModel`

      The model that will power your agent.

      See [models](https://docs.anthropic.com/en/docs/models-overview) for additional details and options.

      - `"claude-opus-5-6"`

        Powerful intelligence for coding, knowledge work, and long-running agents

      - `"claude-sonnet-5-6"`

        Efficient model for coding and agents

      - `"claude-fable-5-2"`

        Built for the most ambitious work in coding, enterprise workflows, and the sciences

      - `"claude-haiku-5-5"`

        Fastest model for high-volume, real-time tasks

      - `"claude-sonnet-5-5"`

        Efficient model for coding and agents

      - `"claude-opus-5-5"`

        Powerful intelligence for coding, knowledge work, and long-running agents

      - `"claude-fable-5-1"`

        Frontier intelligence for ambitious tasks across coding, scientific discovery, and enterprise workflows

      - `"claude-sonnet-5"`

        Efficient model for coding and agents

      - `"claude-fable-5"`

        Next generation of intelligence for the hardest knowledge work and coding problems

      - `"claude-opus-5"`

        Powerful intelligence for long-running agents and coding

      - `"claude-opus-4-8"`

        Powerful intelligence for long-running agents and coding

      - `"claude-opus-4-7"`

        Powerful intelligence for long-running agents and coding

      - `"claude-opus-4-6"`

        Powerful intelligence for long-running agents and coding

      - `"claude-sonnet-4-6"`

        Best combination of speed and intelligence

      - `"claude-haiku-4-5"`

      - `"claude-haiku-4-5-20251001"`

      - `"claude-opus-4-5"`

        **Deprecated**: Will reach end-of-life on January 22, 2027. Please migrate to claude-opus-5-5. Visit https://docs.anthropic.com/en/docs/resources/model-deprecations for more information.

        Powerful intelligence for long-running agents and coding

      - `"claude-opus-4-5-20251101"`

        **Deprecated**: Will reach end-of-life on January 22, 2027. Please migrate to claude-opus-5-5. Visit https://docs.anthropic.com/en/docs/resources/model-deprecations for more information.

        Powerful intelligence for long-running agents and coding

      - `string`

    - `effort: optional BetaManagedAgentsEffortLow or BetaManagedAgentsEffortMedium or BetaManagedAgentsEffortHigh or 2 more`

      How hard Claude works on each inference call. One of `low`, `medium`, `high`, `xhigh`, `max`. Always present; resolved to the per-model default at save time when not supplied.

      - `BetaManagedAgentsEffortLow object`

        Low effort. Favors latency over reasoning depth.

        - `type: "low"`

      - `BetaManagedAgentsEffortMedium object`

        Medium effort. Balances latency and reasoning depth.

        - `type: "medium"`

      - `BetaManagedAgentsEffortHigh object`

        High effort. Favors reasoning depth.

        - `type: "high"`

      - `BetaManagedAgentsEffortXHigh object`

        Extra-high effort. Not all models accept this level.

        - `type: "xhigh"`

      - `BetaManagedAgentsEffortMax object`

        Maximum effort. Favors reasoning depth over latency.

        - `type: "max"`

    - `inference_geo: optional string`

      Geographic region for model inference. When unset, requests fall through to the workspace's default_inference_geo.

    - `speed: optional "standard" or "fast"`

      Inference speed mode. `fast` provides significantly faster output token generation at premium pricing. Defaults to `standard`. Not all models support `fast`; invalid combinations are rejected at create time.

      - `"standard"`

      - `"fast"`

  - `multiagent: BetaManagedAgentsBedrockMultiagent or null`

    Multiagent orchestration configuration. Null when the agent is single-threaded.

    - `BetaManagedAgentsBedrockMultiagentCoordinator object`

      Resolved coordinator topology with a concrete agent roster.

      - `type: "coordinator"`

      - `agents: array of BetaManagedAgentsBedrockMultiagentRosterEntry`

        Agents the coordinator may spawn as session threads, each resolved to a specific version.

        - `BetaManagedAgentsAgentReference object`

          A resolved agent reference with a concrete version.

          - `type: "agent"`

          - `id: string`

          - `version: number`

            format: int32

  - `name: string`

    Human-readable name of the agent.

  - `resource_arn: string or null`

    ARN of the agent itself, not of an IAM role. It never changes. Null for an agent that was created without one.

    maxLength: 512

  - `skills: array of BetaManagedAgentsSandboxSkill`

    Folders of skills available to the agent.

    - `BetaManagedAgentsSandboxPathSkill object`

      A folder in the session's sandbox that contains skills, as returned in API responses.

      - `type: "sandbox_path"`

      - `path: string`

        Absolute path of the folder.

    - `BetaManagedAgentsS3MountSkill object`

      An S3 folder that contains skills, as returned in API responses.

      - `type: "s3_mount"`

      - `mount_path: string`

        Where the folder is mounted in the sandbox.

      - `region: string`

        AWS Region of the bucket.

      - `s3_uri: string`

        The S3 folder, with exactly one trailing `/`. `{session_id}` is returned as written.

  - `system: string or null`

    System prompt. Null until set.

  - `tools: array of BetaManagedAgentsBedrockAgentTool`

    Tool configurations available to the agent, with every default filled in.

    - `BetaManagedAgentsAgentToolset20260401 object`

      - `type: "agent_toolset_20260401"`

      - `configs: array of BetaManagedAgentsAgentToolConfig`

        - `BetaManagedAgentsBashToolConfig object`

          Configuration for the bash tool.

          - `type: "bash"`

          - `enabled: boolean`

          - `name: "bash"`

          - `permission_policy: BetaManagedAgentsAlwaysAllowPolicy or BetaManagedAgentsAlwaysAskPolicy or BetaManagedAgentsAutoPolicy`

            Permission policy for tool execution.

            - `BetaManagedAgentsAlwaysAllowPolicy object`

              Tool calls are automatically approved without user confirmation.

              - `type: "always_allow"`

            - `BetaManagedAgentsAlwaysAskPolicy object`

              Tool calls require user confirmation before execution.

              - `type: "always_ask"`

            - `BetaManagedAgentsAutoPolicy object`

              The server decides each tool call individually: it judges, from the tool, its input, and the session content so far, whether the call is safe to execute or high-risk, and evaluates it to allow when judged safe and to deny when judged high-risk. A call the server cannot reach a judgement on evaluates to ask, or for some causes to deny, for example when the organization is out of credits or has reached a spend limit.

              - `type: "auto"`

        - `BetaManagedAgentsEditToolConfig object`

          Configuration for the edit tool.

          - `type: "edit"`

          - `enabled: boolean`

          - `name: "edit"`

          - `permission_policy: BetaManagedAgentsAlwaysAllowPolicy or BetaManagedAgentsAlwaysAskPolicy or BetaManagedAgentsAutoPolicy`

            Permission policy for tool execution.

            - `BetaManagedAgentsAlwaysAllowPolicy object`

              Tool calls are automatically approved without user confirmation.

            - `BetaManagedAgentsAlwaysAskPolicy object`

              Tool calls require user confirmation before execution.

            - `BetaManagedAgentsAutoPolicy object`

              The server decides each tool call individually: it judges, from the tool, its input, and the session content so far, whether the call is safe to execute or high-risk, and evaluates it to allow when judged safe and to deny when judged high-risk. A call the server cannot reach a judgement on evaluates to ask, or for some causes to deny, for example when the organization is out of credits or has reached a spend limit.

        - `BetaManagedAgentsReadToolConfig object`

          Configuration for the read tool.

          - `type: "read"`

          - `enabled: boolean`

          - `name: "read"`

          - `permission_policy: BetaManagedAgentsAlwaysAllowPolicy or BetaManagedAgentsAlwaysAskPolicy or BetaManagedAgentsAutoPolicy`

            Permission policy for tool execution.

            - `BetaManagedAgentsAlwaysAllowPolicy object`

              Tool calls are automatically approved without user confirmation.

            - `BetaManagedAgentsAlwaysAskPolicy object`

              Tool calls require user confirmation before execution.

            - `BetaManagedAgentsAutoPolicy object`

              The server decides each tool call individually: it judges, from the tool, its input, and the session content so far, whether the call is safe to execute or high-risk, and evaluates it to allow when judged safe and to deny when judged high-risk. A call the server cannot reach a judgement on evaluates to ask, or for some causes to deny, for example when the organization is out of credits or has reached a spend limit.

        - `BetaManagedAgentsWriteToolConfig object`

          Configuration for the write tool.

          - `type: "write"`

          - `enabled: boolean`

          - `name: "write"`

          - `permission_policy: BetaManagedAgentsAlwaysAllowPolicy or BetaManagedAgentsAlwaysAskPolicy or BetaManagedAgentsAutoPolicy`

            Permission policy for tool execution.

            - `BetaManagedAgentsAlwaysAllowPolicy object`

              Tool calls are automatically approved without user confirmation.

            - `BetaManagedAgentsAlwaysAskPolicy object`

              Tool calls require user confirmation before execution.

            - `BetaManagedAgentsAutoPolicy object`

              The server decides each tool call individually: it judges, from the tool, its input, and the session content so far, whether the call is safe to execute or high-risk, and evaluates it to allow when judged safe and to deny when judged high-risk. A call the server cannot reach a judgement on evaluates to ask, or for some causes to deny, for example when the organization is out of credits or has reached a spend limit.

        - `BetaManagedAgentsGlobToolConfig object`

          Configuration for the glob tool.

          - `type: "glob"`

          - `enabled: boolean`

          - `name: "glob"`

          - `permission_policy: BetaManagedAgentsAlwaysAllowPolicy or BetaManagedAgentsAlwaysAskPolicy or BetaManagedAgentsAutoPolicy`

            Permission policy for tool execution.

            - `BetaManagedAgentsAlwaysAllowPolicy object`

              Tool calls are automatically approved without user confirmation.

            - `BetaManagedAgentsAlwaysAskPolicy object`

              Tool calls require user confirmation before execution.

            - `BetaManagedAgentsAutoPolicy object`

              The server decides each tool call individually: it judges, from the tool, its input, and the session content so far, whether the call is safe to execute or high-risk, and evaluates it to allow when judged safe and to deny when judged high-risk. A call the server cannot reach a judgement on evaluates to ask, or for some causes to deny, for example when the organization is out of credits or has reached a spend limit.

        - `BetaManagedAgentsGrepToolConfig object`

          Configuration for the grep tool.

          - `type: "grep"`

          - `enabled: boolean`

          - `name: "grep"`

          - `permission_policy: BetaManagedAgentsAlwaysAllowPolicy or BetaManagedAgentsAlwaysAskPolicy or BetaManagedAgentsAutoPolicy`

            Permission policy for tool execution.

            - `BetaManagedAgentsAlwaysAllowPolicy object`

              Tool calls are automatically approved without user confirmation.

            - `BetaManagedAgentsAlwaysAskPolicy object`

              Tool calls require user confirmation before execution.

            - `BetaManagedAgentsAutoPolicy object`

              The server decides each tool call individually: it judges, from the tool, its input, and the session content so far, whether the call is safe to execute or high-risk, and evaluates it to allow when judged safe and to deny when judged high-risk. A call the server cannot reach a judgement on evaluates to ask, or for some causes to deny, for example when the organization is out of credits or has reached a spend limit.

        - `BetaManagedAgentsWebFetchToolConfig object`

          Configuration for the web_fetch tool.

          - `type: "web_fetch"`

          - `enabled: boolean`

          - `name: "web_fetch"`

          - `permission_policy: BetaManagedAgentsAlwaysAllowPolicy or BetaManagedAgentsAlwaysAskPolicy or BetaManagedAgentsAutoPolicy`

            Permission policy for tool execution.

            - `BetaManagedAgentsAlwaysAllowPolicy object`

              Tool calls are automatically approved without user confirmation.

            - `BetaManagedAgentsAlwaysAskPolicy object`

              Tool calls require user confirmation before execution.

            - `BetaManagedAgentsAutoPolicy object`

              The server decides each tool call individually: it judges, from the tool, its input, and the session content so far, whether the call is safe to execute or high-risk, and evaluates it to allow when judged safe and to deny when judged high-risk. A call the server cannot reach a judgement on evaluates to ask, or for some causes to deny, for example when the organization is out of credits or has reached a spend limit.

          - `url_sources: BetaManagedAgentsWebFetchURLSources or null`

            Which sources contribute URLs the tool may fetch, always in the object form. Null when not set, which allows every source.

            - `client_tool_results: BetaManagedAgentsWebFetchURLSourceToolFilter or null`

              Which custom tools' results contribute URLs that may be fetched. Null when not set, which allows every custom tool's results.

              - `BetaManagedAgentsWebFetchURLSourceAll object`

                Every URL from this source may be fetched. This is the default.

                - `type: "all"`

              - `BetaManagedAgentsWebFetchURLSourceNone object`

                This source contributes no URLs that may be fetched.

                - `type: "none"`

              - `BetaManagedAgentsWebFetchURLSourceOnly object`

                Only the named tools' results contribute URLs that may be fetched.

                - `type: "only"`

                - `tools: array of BetaManagedAgentsWebFetchURLSourceToolReference`

                  The tools whose results contribute. Between 1 and 128 entries, each with a different name. An empty list is rejected; use "none" to allow no tool's results.

                  - `type: "tool_reference"`

                    Must be "tool_reference".

                  - `name: string`

                    Name of the tool. Compared exactly, so upper and lower case letters are different.

                    minLength: 1, maxLength: 128

              - `BetaManagedAgentsWebFetchURLSourceExcept object`

                Every tool's results contribute URLs that may be fetched, except the named tools' results.

                - `type: "except"`

                - `tools: array of BetaManagedAgentsWebFetchURLSourceToolReference`

                  The tools whose results do not contribute. Between 1 and 128 entries, each with a different name. An empty list is rejected; use "all" to leave out no tool's results.

                  - `type: "tool_reference"`

                    Must be "tool_reference".

                  - `name: string`

                    Name of the tool. Compared exactly, so upper and lower case letters are different.

                    minLength: 1, maxLength: 128

            - `server_tool_results: BetaManagedAgentsWebFetchURLSourceToolFilter or null`

              Which of the web_search and web_fetch tools' results contribute URLs that may be fetched. Null when not set, which allows both.

            - `user_input: BetaManagedAgentsWebFetchURLSourceUserInput or null`

              Whether URLs in the text of user messages may be fetched. Null when not set, which allows them.

              - `BetaManagedAgentsWebFetchURLSourceAll object`

                Every URL from this source may be fetched. This is the default.

              - `BetaManagedAgentsWebFetchURLSourceNone object`

                This source contributes no URLs that may be fetched.

          - `allowed_domains: optional array of string`

          - `blocked_domains: optional array of string`

          - `max_content_tokens: optional number or null`

            format: int32

        - `BetaManagedAgentsWebSearchToolConfig object`

          Configuration for the web_search tool.

          - `type: "web_search"`

          - `enabled: boolean`

          - `name: "web_search"`

          - `permission_policy: BetaManagedAgentsAlwaysAllowPolicy or BetaManagedAgentsAlwaysAskPolicy or BetaManagedAgentsAutoPolicy`

            Permission policy for tool execution.

            - `BetaManagedAgentsAlwaysAllowPolicy object`

              Tool calls are automatically approved without user confirmation.

            - `BetaManagedAgentsAlwaysAskPolicy object`

              Tool calls require user confirmation before execution.

            - `BetaManagedAgentsAutoPolicy object`

              The server decides each tool call individually: it judges, from the tool, its input, and the session content so far, whether the call is safe to execute or high-risk, and evaluates it to allow when judged safe and to deny when judged high-risk. A call the server cannot reach a judgement on evaluates to ask, or for some causes to deny, for example when the organization is out of credits or has reached a spend limit.

          - `allowed_domains: optional array of string`

          - `blocked_domains: optional array of string`

          - `user_location: optional BetaManagedAgentsUserLocation or null`

            Approximate user location for search result localization.

            - `type: "approximate"`

              Location precision. Only "approximate" is supported.

            - `city: optional string or null`

              City name.

              minLength: 1, maxLength: 255

            - `country: optional string or null`

              Two-letter ISO 3166-1 country code, uppercase.

              pattern: ^[A-Z]{2}$

            - `region: optional string or null`

              Region or state name.

              minLength: 1, maxLength: 255

            - `timezone: optional string or null`

              IANA timezone identifier, e.g. "America/Los_Angeles".

              minLength: 1, maxLength: 255

      - `default_config: BetaManagedAgentsAgentToolsetDefaultConfig`

        Resolved default configuration for agent tools.

        - `enabled: boolean`

        - `permission_policy: BetaManagedAgentsAlwaysAllowPolicy or BetaManagedAgentsAlwaysAskPolicy or BetaManagedAgentsAutoPolicy`

          Permission policy for tool execution.

          - `BetaManagedAgentsAlwaysAllowPolicy object`

            Tool calls are automatically approved without user confirmation.

          - `BetaManagedAgentsAlwaysAskPolicy object`

            Tool calls require user confirmation before execution.

          - `BetaManagedAgentsAutoPolicy object`

            The server decides each tool call individually: it judges, from the tool, its input, and the session content so far, whether the call is safe to execute or high-risk, and evaluates it to allow when judged safe and to deny when judged high-risk. A call the server cannot reach a judgement on evaluates to ask, or for some causes to deny, for example when the organization is out of credits or has reached a spend limit.

    - `BetaManagedAgentsMCPToolset object`

      - `type: "mcp_toolset"`

      - `configs: array of BetaManagedAgentsMCPToolConfig`

        - `enabled: boolean`

        - `name: string`

        - `permission_policy: BetaManagedAgentsAlwaysAllowPolicy or BetaManagedAgentsAlwaysAskPolicy or BetaManagedAgentsAutoPolicy`

          Permission policy for tool execution.

          - `BetaManagedAgentsAlwaysAllowPolicy object`

            Tool calls are automatically approved without user confirmation.

          - `BetaManagedAgentsAlwaysAskPolicy object`

            Tool calls require user confirmation before execution.

          - `BetaManagedAgentsAutoPolicy object`

            The server decides each tool call individually: it judges, from the tool, its input, and the session content so far, whether the call is safe to execute or high-risk, and evaluates it to allow when judged safe and to deny when judged high-risk. A call the server cannot reach a judgement on evaluates to ask, or for some causes to deny, for example when the organization is out of credits or has reached a spend limit.

      - `default_config: BetaManagedAgentsMCPToolsetDefaultConfig`

        Resolved default configuration for all tools from an MCP server.

        - `enabled: boolean`

        - `permission_policy: BetaManagedAgentsAlwaysAllowPolicy or BetaManagedAgentsAlwaysAskPolicy or BetaManagedAgentsAutoPolicy`

          Permission policy for tool execution.

          - `BetaManagedAgentsAlwaysAllowPolicy object`

            Tool calls are automatically approved without user confirmation.

          - `BetaManagedAgentsAlwaysAskPolicy object`

            Tool calls require user confirmation before execution.

          - `BetaManagedAgentsAutoPolicy object`

            The server decides each tool call individually: it judges, from the tool, its input, and the session content so far, whether the call is safe to execute or high-risk, and evaluates it to allow when judged safe and to deny when judged high-risk. A call the server cannot reach a judgement on evaluates to ask, or for some causes to deny, for example when the organization is out of credits or has reached a spend limit.

      - `mcp_server_name: string`

    - `BetaManagedAgentsCustomTool object`

      A custom tool as returned in API responses.

      - `type: "custom"`

      - `description: string`

      - `input_schema: BetaManagedAgentsCustomToolInputSchema`

        JSON Schema for custom tool input parameters.

        - `type: "object"`

        - `properties: optional map[unknown] or null`

        - `required: optional array of string or null`

      - `name: string`

      - `permission_policy: optional BetaManagedAgentsAlwaysAllowPolicy or BetaManagedAgentsAlwaysAskPolicy or BetaManagedAgentsAutoPolicy`

        Permission policy for this tool. Can be absent when none was set, which means always_allow.

        - `BetaManagedAgentsAlwaysAllowPolicy object`

          Tool calls are automatically approved without user confirmation.

        - `BetaManagedAgentsAlwaysAskPolicy object`

          Tool calls require user confirmation before execution.

        - `BetaManagedAgentsAutoPolicy object`

          The server decides each tool call individually: it judges, from the tool, its input, and the session content so far, whether the call is safe to execute or high-risk, and evaluates it to allow when judged safe and to deny when judged high-risk. A call the server cannot reach a judgement on evaluates to ask, or for some causes to deny, for example when the organization is out of credits or has reached a spend limit.

    - `BetaManagedAgentsMemoryToolset20261030 object`

      The memory toolset of an agent, with every default filled in.

      - `type: "memory_toolset_20261030"`

      - `configs: array of BetaManagedAgentsMemoryToolConfig`

        The entries the request sent, in its order. Empty if it sent none.

        - `type: BetaManagedAgentsMemoryToolName`

          The same value as `name`.

          - `"memory_list"`

          - `"memory_read"`

          - `"memory_search"`

          - `"memory_write"`

          - `"memory_str_replace"`

          - `"memory_append"`

          - `"memory_delete"`

        - `enabled: boolean`

        - `name: BetaManagedAgentsMemoryToolName`

          Memory tool identifier. `memory_list`, `memory_read` and `memory_search` read. `memory_write`, `memory_str_replace`, `memory_append` and `memory_delete` write.

        - `permission_policy: BetaManagedAgentsAlwaysAllowPolicy or BetaManagedAgentsAlwaysAskPolicy or BetaManagedAgentsAutoPolicy`

          Permission policy for tool execution.

          - `BetaManagedAgentsAlwaysAllowPolicy object`

            Tool calls are automatically approved without user confirmation.

          - `BetaManagedAgentsAlwaysAskPolicy object`

            Tool calls require user confirmation before execution.

          - `BetaManagedAgentsAutoPolicy object`

            The server decides each tool call individually: it judges, from the tool, its input, and the session content so far, whether the call is safe to execute or high-risk, and evaluates it to allow when judged safe and to deny when judged high-risk. A call the server cannot reach a judgement on evaluates to ask, or for some causes to deny, for example when the organization is out of credits or has reached a spend limit.

      - `default_config: BetaManagedAgentsAgentToolsetDefaultConfig`

        Resolved default configuration for agent tools.

  - `updated_at: string`

    When this version was written.

    format: date-time

  - `version: number`

    The agent's current version. Starts at 1 and increments when an update changes the agent.

    format: int32

  - `execution_identity: optional BetaManagedAgentsBedrockExecutionIdentity or null`

    The IAM role that a session of this agent can take when its create-session request names no role (see the text of `execution_identity` on create session), as an object: `{"type": "aws_role", "role_arn": "<role ARN>"}`. This field does not limit the roles of the agent's sessions: a create-session request can name another role. It is not the execution role of the session's sandbox. This field is null only for an agent that was stored with no role, which no request can create.

    - `BetaManagedAgentsAWSRoleExecutionIdentity object`

      An AWS IAM role principal as returned in API responses.

      - `type: "aws_role"`

      - `role_arn: string`

        The IAM role's ARN.

#### Example

```bash
curl https://bedrock.$AWS_REGION.amazonaws.com/anthropic/v1/agents/$AGENT_ID \
    -H 'Content-Type: application/json' \
    -H 'anthropic-version: 2026-10-21' \
    -H 'anthropic-beta: managed-agents-2026-04-01' \
    --aws-sigv4 "aws:amz:$AWS_REGION:bedrock" \
    --user "$AWS_ACCESS_KEY_ID:$AWS_SECRET_ACCESS_KEY" \
    -H "x-amz-security-token: $AWS_SESSION_TOKEN" \
    -d '{
          "system": "You are a general-purpose agent that can research, write code, run commands, and use connected tools to complete the user'\''s task end to end.",
          "version": 1
        }'
```

##### Response (200)

```json
{
  "id": "agent_011CZkYpogX7uDKUyvBTophP",
  "archived_at": null,
  "created_at": "2026-03-15T10:00:00Z",
  "created_by": {
    "arn": "arn:aws:iam::111122223333:role/ExampleRole",
    "role_id": "AROAEXAMPLEID",
    "type": "role_actor"
  },
  "description": "A general-purpose starter agent.",
  "mcp_servers": [
    {
      "gateway_arn": "arn:aws:bedrock-agentcore:us-east-1:111122223333:gateway/example-gateway-a1b2c3d4e5",
      "name": "example-mcp",
      "type": "aws_agentcore_gateway"
    }
  ],
  "metadata": {
    "foo": "bar"
  },
  "model": {
    "id": "us.anthropic.claude-sonnet-5-5",
    "effort": {
      "type": "low"
    },
    "inference_geo": "inference_geo",
    "speed": "standard"
  },
  "multiagent": null,
  "name": "My First Agent",
  "resource_arn": null,
  "skills": [
    {
      "path": "/workspace/skills",
      "type": "sandbox_path"
    }
  ],
  "system": "You are a general-purpose agent that can research, write code, run commands, and use connected tools to complete the user's task end to end.",
  "tools": [
    {
      "configs": [],
      "default_config": {
        "enabled": true,
        "permission_policy": {
          "type": "always_ask"
        }
      },
      "type": "agent_toolset_20260401"
    },
    {
      "configs": [],
      "default_config": {
        "enabled": true,
        "permission_policy": {
          "type": "always_ask"
        }
      },
      "mcp_server_name": "example-mcp",
      "type": "mcp_toolset"
    }
  ],
  "type": "agent",
  "updated_at": "2026-03-15T10:00:00Z",
  "version": 1,
  "execution_identity": {
    "role_arn": "arn:aws:iam::111122223333:role/ExampleAgentRole",
    "type": "aws_role"
  }
}
```

### Archive Agent

**POST** `/anthropic/v1/agents/{agent_id}/archive`

Archive Agent

#### Path parameters

- `agent_id: string`

  Unique identifier of the agent to archive.

#### Headers

- `"anthropic-version": optional string`

  The version of the Claude API you want to use.

  Read more about versioning and our version history [here](https://platform.claude.com/docs/en/api/versioning?sdk=http).

- `"anthropic-beta": optional array of AnthropicBeta`

  This endpoint is in beta: requests must send `managed-agents-2026-04-01` in this header.

  - `string`

  - `"computer-use-2024-10-22"`

  - `"computer-use-2025-01-24"`

  - `"output-128k-2025-02-19"`

  - `"mcp-client-2025-04-04"`

  - `"mcp-client-2025-11-20"`

  - `"dev-full-thinking-2025-05-14"`

  - `"interleaved-thinking-2025-05-14"`

  - `"code-execution-2025-05-22"`

  - `"context-1m-2025-08-07"`

  - `"context-management-2025-06-27"`

  - `"model-context-window-exceeded-2025-08-26"`

  - `"fast-mode-2026-02-01"`

  - `"output-300k-2026-03-24"`

  - `"user-profiles-2026-03-24"`

  - `"user-profiles-2026-08-18"`

  - `"user-profiles-2026-09-04"`

  - `"advisor-tool-2026-03-01"`

  - `"managed-agents-2026-04-01"`

  - `"dreaming-2026-04-21"`

  - `"thinking-token-count-2026-05-13"`

  - `"server-side-fallback-2026-06-01"`

  - `"server-side-fallback-2026-07-01"`

  - `"fallback-credit-2026-06-01"`

  - `"fallback-credit-2026-07-01"`

  - `"agent-memory-2026-07-22"`

  - `"mid-conversation-tool-changes-2026-07-01"`

  - `"compact-2026-01-12"`

  - `"computer-use-2025-11-24"`

  - `"mcp-tunnels-2026-06-22"`

  - `"structured-outputs-2025-11-13"`

  - `"task-budgets-2026-03-13"`

  - `"thinking-display-updates-2026-08-18"`

  - `"mid-conversation-output-config-2026-07-01"`

  - `"thinking-binding-controls-2026-08-01"`

  - `"mid-conversation-system-clear-at-2026-08-21"`

  - `"compact-2026-09-04"`

  - `"inline-tools-2026-09-15"`

  - `"mcp-client-2026-09-15"`

  - `"ce-plugins-2026-09-01"`

  - `"spend-limit-reads-2026-09-26"`

  - `"telemetry-destinations-2026-08-11"`

  - `"webhooks-2026-10-07"`

  - `"admin-user-sign-out-2026-10-08"`

  - `"message-threads-2026-08-12"`

  - `"analytics-usage-cost-2026-08-24"`

  - `"experimental-claude-tag-2026-10-21"`

  - `"admin-ip-allowlist-2026-10-22"`

  - `"ce-claude-code-managed-settings-2026-10-06"`

  - `"ce-connectors-2026-09-16"`

  - `"ce-project-tags-2026-10-09"`

  - `"efs-2026-10-01"`

  - `"google-managed-data-controls-2026-09-01"`

  - `"mcp-client-2026-11-21"`

  - `"platform-efs-attestation-2026-11-05"`

  - `"resumption-2026-10-08"`

  - `"thinking-display-titles-2026-12-01"`

  - `"user-profiles-billing-2026-10-01"`

#### Returns

- `BetaManagedAgentsBedrockAgent object`

  A Managed Agents `agent` on Amazon Bedrock.

  - `type: "agent"`

  - `id: string`

    Unique identifier of the agent.

    pattern: ^agent_(local_)?01[1-9A-HJ-NP-Za-km-z]{22}$

  - `archived_at: string or null`

    When the agent was archived. Null if not archived.

    format: date-time

  - `created_at: string`

    When version 1 was created. The same on every version.

    format: date-time

  - `created_by: BetaManagedAgentsCallerIdentity or null`

    The caller that created the agent. The same on every version. Null when no creator was recorded.

    - `BetaManagedAgentsPersonActor object`

      A person who signed in through an identity provider.

      - `type: "person_actor"`

      - `issuer: string`

        The person's identity provider.

        maxLength: 512

      - `subject: string`

        The person's subject at that identity provider.

        maxLength: 1024

    - `BetaManagedAgentsRoleActor object`

      An IAM role.

      - `type: "role_actor"`

      - `arn: string`

        The IAM role's ARN.

        maxLength: 768

      - `role_id: string`

        The IAM role's unique ID.

        maxLength: 128

    - `BetaManagedAgentsIAMUserActor object`

      An IAM user.

      - `type: "iam_user_actor"`

      - `arn: string`

        The IAM user's ARN at the time of the request. Renaming the user changes its ARN and not its ID.

        maxLength: 768

      - `iam_user_id: string`

        The IAM user's unique ID.

        maxLength: 128

    - `BetaManagedAgentsRootUserActor object`

      The root user of an AWS account.

      - `type: "root_user_actor"`

      - `arn: string`

        The root user's ARN.

        maxLength: 768

  - `description: string or null`

    Description of what the agent does. Null until set.

  - `mcp_servers: array of BetaManagedAgentsGatewayMCPServer`

    MCP servers the agent connects to.

    - `BetaManagedAgentsAWSAgentCoreGatewayMCPServer object`

      MCP server connection through an Amazon Bedrock AgentCore gateway as returned in API responses.

      - `type: "aws_agentcore_gateway"`

      - `gateway_arn: string`

        ARN of the gateway.

      - `name: string`

        Unique name of this server, referenced by mcp_toolset configurations.

  - `metadata: map[string]`

    Arbitrary key-value metadata.

  - `model: BetaManagedAgentsModelConfig`

    Model the agent uses.

    - `id: BetaManagedAgentsModel`

      The model that will power your agent.

      See [models](https://docs.anthropic.com/en/docs/models-overview) for additional details and options.

      - `"claude-opus-5-6"`

        Powerful intelligence for coding, knowledge work, and long-running agents

      - `"claude-sonnet-5-6"`

        Efficient model for coding and agents

      - `"claude-fable-5-2"`

        Built for the most ambitious work in coding, enterprise workflows, and the sciences

      - `"claude-haiku-5-5"`

        Fastest model for high-volume, real-time tasks

      - `"claude-sonnet-5-5"`

        Efficient model for coding and agents

      - `"claude-opus-5-5"`

        Powerful intelligence for coding, knowledge work, and long-running agents

      - `"claude-fable-5-1"`

        Frontier intelligence for ambitious tasks across coding, scientific discovery, and enterprise workflows

      - `"claude-sonnet-5"`

        Efficient model for coding and agents

      - `"claude-fable-5"`

        Next generation of intelligence for the hardest knowledge work and coding problems

      - `"claude-opus-5"`

        Powerful intelligence for long-running agents and coding

      - `"claude-opus-4-8"`

        Powerful intelligence for long-running agents and coding

      - `"claude-opus-4-7"`

        Powerful intelligence for long-running agents and coding

      - `"claude-opus-4-6"`

        Powerful intelligence for long-running agents and coding

      - `"claude-sonnet-4-6"`

        Best combination of speed and intelligence

      - `"claude-haiku-4-5"`

      - `"claude-haiku-4-5-20251001"`

      - `"claude-opus-4-5"`

        **Deprecated**: Will reach end-of-life on January 22, 2027. Please migrate to claude-opus-5-5. Visit https://docs.anthropic.com/en/docs/resources/model-deprecations for more information.

        Powerful intelligence for long-running agents and coding

      - `"claude-opus-4-5-20251101"`

        **Deprecated**: Will reach end-of-life on January 22, 2027. Please migrate to claude-opus-5-5. Visit https://docs.anthropic.com/en/docs/resources/model-deprecations for more information.

        Powerful intelligence for long-running agents and coding

      - `string`

    - `effort: optional BetaManagedAgentsEffortLow or BetaManagedAgentsEffortMedium or BetaManagedAgentsEffortHigh or 2 more`

      How hard Claude works on each inference call. One of `low`, `medium`, `high`, `xhigh`, `max`. Always present; resolved to the per-model default at save time when not supplied.

      - `BetaManagedAgentsEffortLow object`

        Low effort. Favors latency over reasoning depth.

        - `type: "low"`

      - `BetaManagedAgentsEffortMedium object`

        Medium effort. Balances latency and reasoning depth.

        - `type: "medium"`

      - `BetaManagedAgentsEffortHigh object`

        High effort. Favors reasoning depth.

        - `type: "high"`

      - `BetaManagedAgentsEffortXHigh object`

        Extra-high effort. Not all models accept this level.

        - `type: "xhigh"`

      - `BetaManagedAgentsEffortMax object`

        Maximum effort. Favors reasoning depth over latency.

        - `type: "max"`

    - `inference_geo: optional string`

      Geographic region for model inference. When unset, requests fall through to the workspace's default_inference_geo.

    - `speed: optional "standard" or "fast"`

      Inference speed mode. `fast` provides significantly faster output token generation at premium pricing. Defaults to `standard`. Not all models support `fast`; invalid combinations are rejected at create time.

      - `"standard"`

      - `"fast"`

  - `multiagent: BetaManagedAgentsBedrockMultiagent or null`

    Multiagent orchestration configuration. Null when the agent is single-threaded.

    - `BetaManagedAgentsBedrockMultiagentCoordinator object`

      Resolved coordinator topology with a concrete agent roster.

      - `type: "coordinator"`

      - `agents: array of BetaManagedAgentsBedrockMultiagentRosterEntry`

        Agents the coordinator may spawn as session threads, each resolved to a specific version.

        - `BetaManagedAgentsAgentReference object`

          A resolved agent reference with a concrete version.

          - `type: "agent"`

          - `id: string`

          - `version: number`

            format: int32

  - `name: string`

    Human-readable name of the agent.

  - `resource_arn: string or null`

    ARN of the agent itself, not of an IAM role. It never changes. Null for an agent that was created without one.

    maxLength: 512

  - `skills: array of BetaManagedAgentsSandboxSkill`

    Folders of skills available to the agent.

    - `BetaManagedAgentsSandboxPathSkill object`

      A folder in the session's sandbox that contains skills, as returned in API responses.

      - `type: "sandbox_path"`

      - `path: string`

        Absolute path of the folder.

    - `BetaManagedAgentsS3MountSkill object`

      An S3 folder that contains skills, as returned in API responses.

      - `type: "s3_mount"`

      - `mount_path: string`

        Where the folder is mounted in the sandbox.

      - `region: string`

        AWS Region of the bucket.

      - `s3_uri: string`

        The S3 folder, with exactly one trailing `/`. `{session_id}` is returned as written.

  - `system: string or null`

    System prompt. Null until set.

  - `tools: array of BetaManagedAgentsBedrockAgentTool`

    Tool configurations available to the agent, with every default filled in.

    - `BetaManagedAgentsAgentToolset20260401 object`

      - `type: "agent_toolset_20260401"`

      - `configs: array of BetaManagedAgentsAgentToolConfig`

        - `BetaManagedAgentsBashToolConfig object`

          Configuration for the bash tool.

          - `type: "bash"`

          - `enabled: boolean`

          - `name: "bash"`

          - `permission_policy: BetaManagedAgentsAlwaysAllowPolicy or BetaManagedAgentsAlwaysAskPolicy or BetaManagedAgentsAutoPolicy`

            Permission policy for tool execution.

            - `BetaManagedAgentsAlwaysAllowPolicy object`

              Tool calls are automatically approved without user confirmation.

              - `type: "always_allow"`

            - `BetaManagedAgentsAlwaysAskPolicy object`

              Tool calls require user confirmation before execution.

              - `type: "always_ask"`

            - `BetaManagedAgentsAutoPolicy object`

              The server decides each tool call individually: it judges, from the tool, its input, and the session content so far, whether the call is safe to execute or high-risk, and evaluates it to allow when judged safe and to deny when judged high-risk. A call the server cannot reach a judgement on evaluates to ask, or for some causes to deny, for example when the organization is out of credits or has reached a spend limit.

              - `type: "auto"`

        - `BetaManagedAgentsEditToolConfig object`

          Configuration for the edit tool.

          - `type: "edit"`

          - `enabled: boolean`

          - `name: "edit"`

          - `permission_policy: BetaManagedAgentsAlwaysAllowPolicy or BetaManagedAgentsAlwaysAskPolicy or BetaManagedAgentsAutoPolicy`

            Permission policy for tool execution.

            - `BetaManagedAgentsAlwaysAllowPolicy object`

              Tool calls are automatically approved without user confirmation.

            - `BetaManagedAgentsAlwaysAskPolicy object`

              Tool calls require user confirmation before execution.

            - `BetaManagedAgentsAutoPolicy object`

              The server decides each tool call individually: it judges, from the tool, its input, and the session content so far, whether the call is safe to execute or high-risk, and evaluates it to allow when judged safe and to deny when judged high-risk. A call the server cannot reach a judgement on evaluates to ask, or for some causes to deny, for example when the organization is out of credits or has reached a spend limit.

        - `BetaManagedAgentsReadToolConfig object`

          Configuration for the read tool.

          - `type: "read"`

          - `enabled: boolean`

          - `name: "read"`

          - `permission_policy: BetaManagedAgentsAlwaysAllowPolicy or BetaManagedAgentsAlwaysAskPolicy or BetaManagedAgentsAutoPolicy`

            Permission policy for tool execution.

            - `BetaManagedAgentsAlwaysAllowPolicy object`

              Tool calls are automatically approved without user confirmation.

            - `BetaManagedAgentsAlwaysAskPolicy object`

              Tool calls require user confirmation before execution.

            - `BetaManagedAgentsAutoPolicy object`

              The server decides each tool call individually: it judges, from the tool, its input, and the session content so far, whether the call is safe to execute or high-risk, and evaluates it to allow when judged safe and to deny when judged high-risk. A call the server cannot reach a judgement on evaluates to ask, or for some causes to deny, for example when the organization is out of credits or has reached a spend limit.

        - `BetaManagedAgentsWriteToolConfig object`

          Configuration for the write tool.

          - `type: "write"`

          - `enabled: boolean`

          - `name: "write"`

          - `permission_policy: BetaManagedAgentsAlwaysAllowPolicy or BetaManagedAgentsAlwaysAskPolicy or BetaManagedAgentsAutoPolicy`

            Permission policy for tool execution.

            - `BetaManagedAgentsAlwaysAllowPolicy object`

              Tool calls are automatically approved without user confirmation.

            - `BetaManagedAgentsAlwaysAskPolicy object`

              Tool calls require user confirmation before execution.

            - `BetaManagedAgentsAutoPolicy object`

              The server decides each tool call individually: it judges, from the tool, its input, and the session content so far, whether the call is safe to execute or high-risk, and evaluates it to allow when judged safe and to deny when judged high-risk. A call the server cannot reach a judgement on evaluates to ask, or for some causes to deny, for example when the organization is out of credits or has reached a spend limit.

        - `BetaManagedAgentsGlobToolConfig object`

          Configuration for the glob tool.

          - `type: "glob"`

          - `enabled: boolean`

          - `name: "glob"`

          - `permission_policy: BetaManagedAgentsAlwaysAllowPolicy or BetaManagedAgentsAlwaysAskPolicy or BetaManagedAgentsAutoPolicy`

            Permission policy for tool execution.

            - `BetaManagedAgentsAlwaysAllowPolicy object`

              Tool calls are automatically approved without user confirmation.

            - `BetaManagedAgentsAlwaysAskPolicy object`

              Tool calls require user confirmation before execution.

            - `BetaManagedAgentsAutoPolicy object`

              The server decides each tool call individually: it judges, from the tool, its input, and the session content so far, whether the call is safe to execute or high-risk, and evaluates it to allow when judged safe and to deny when judged high-risk. A call the server cannot reach a judgement on evaluates to ask, or for some causes to deny, for example when the organization is out of credits or has reached a spend limit.

        - `BetaManagedAgentsGrepToolConfig object`

          Configuration for the grep tool.

          - `type: "grep"`

          - `enabled: boolean`

          - `name: "grep"`

          - `permission_policy: BetaManagedAgentsAlwaysAllowPolicy or BetaManagedAgentsAlwaysAskPolicy or BetaManagedAgentsAutoPolicy`

            Permission policy for tool execution.

            - `BetaManagedAgentsAlwaysAllowPolicy object`

              Tool calls are automatically approved without user confirmation.

            - `BetaManagedAgentsAlwaysAskPolicy object`

              Tool calls require user confirmation before execution.

            - `BetaManagedAgentsAutoPolicy object`

              The server decides each tool call individually: it judges, from the tool, its input, and the session content so far, whether the call is safe to execute or high-risk, and evaluates it to allow when judged safe and to deny when judged high-risk. A call the server cannot reach a judgement on evaluates to ask, or for some causes to deny, for example when the organization is out of credits or has reached a spend limit.

        - `BetaManagedAgentsWebFetchToolConfig object`

          Configuration for the web_fetch tool.

          - `type: "web_fetch"`

          - `enabled: boolean`

          - `name: "web_fetch"`

          - `permission_policy: BetaManagedAgentsAlwaysAllowPolicy or BetaManagedAgentsAlwaysAskPolicy or BetaManagedAgentsAutoPolicy`

            Permission policy for tool execution.

            - `BetaManagedAgentsAlwaysAllowPolicy object`

              Tool calls are automatically approved without user confirmation.

            - `BetaManagedAgentsAlwaysAskPolicy object`

              Tool calls require user confirmation before execution.

            - `BetaManagedAgentsAutoPolicy object`

              The server decides each tool call individually: it judges, from the tool, its input, and the session content so far, whether the call is safe to execute or high-risk, and evaluates it to allow when judged safe and to deny when judged high-risk. A call the server cannot reach a judgement on evaluates to ask, or for some causes to deny, for example when the organization is out of credits or has reached a spend limit.

          - `url_sources: BetaManagedAgentsWebFetchURLSources or null`

            Which sources contribute URLs the tool may fetch, always in the object form. Null when not set, which allows every source.

            - `client_tool_results: BetaManagedAgentsWebFetchURLSourceToolFilter or null`

              Which custom tools' results contribute URLs that may be fetched. Null when not set, which allows every custom tool's results.

              - `BetaManagedAgentsWebFetchURLSourceAll object`

                Every URL from this source may be fetched. This is the default.

                - `type: "all"`

              - `BetaManagedAgentsWebFetchURLSourceNone object`

                This source contributes no URLs that may be fetched.

                - `type: "none"`

              - `BetaManagedAgentsWebFetchURLSourceOnly object`

                Only the named tools' results contribute URLs that may be fetched.

                - `type: "only"`

                - `tools: array of BetaManagedAgentsWebFetchURLSourceToolReference`

                  The tools whose results contribute. Between 1 and 128 entries, each with a different name. An empty list is rejected; use "none" to allow no tool's results.

                  - `type: "tool_reference"`

                    Must be "tool_reference".

                  - `name: string`

                    Name of the tool. Compared exactly, so upper and lower case letters are different.

                    minLength: 1, maxLength: 128

              - `BetaManagedAgentsWebFetchURLSourceExcept object`

                Every tool's results contribute URLs that may be fetched, except the named tools' results.

                - `type: "except"`

                - `tools: array of BetaManagedAgentsWebFetchURLSourceToolReference`

                  The tools whose results do not contribute. Between 1 and 128 entries, each with a different name. An empty list is rejected; use "all" to leave out no tool's results.

                  - `type: "tool_reference"`

                    Must be "tool_reference".

                  - `name: string`

                    Name of the tool. Compared exactly, so upper and lower case letters are different.

                    minLength: 1, maxLength: 128

            - `server_tool_results: BetaManagedAgentsWebFetchURLSourceToolFilter or null`

              Which of the web_search and web_fetch tools' results contribute URLs that may be fetched. Null when not set, which allows both.

            - `user_input: BetaManagedAgentsWebFetchURLSourceUserInput or null`

              Whether URLs in the text of user messages may be fetched. Null when not set, which allows them.

              - `BetaManagedAgentsWebFetchURLSourceAll object`

                Every URL from this source may be fetched. This is the default.

              - `BetaManagedAgentsWebFetchURLSourceNone object`

                This source contributes no URLs that may be fetched.

          - `allowed_domains: optional array of string`

          - `blocked_domains: optional array of string`

          - `max_content_tokens: optional number or null`

            format: int32

        - `BetaManagedAgentsWebSearchToolConfig object`

          Configuration for the web_search tool.

          - `type: "web_search"`

          - `enabled: boolean`

          - `name: "web_search"`

          - `permission_policy: BetaManagedAgentsAlwaysAllowPolicy or BetaManagedAgentsAlwaysAskPolicy or BetaManagedAgentsAutoPolicy`

            Permission policy for tool execution.

            - `BetaManagedAgentsAlwaysAllowPolicy object`

              Tool calls are automatically approved without user confirmation.

            - `BetaManagedAgentsAlwaysAskPolicy object`

              Tool calls require user confirmation before execution.

            - `BetaManagedAgentsAutoPolicy object`

              The server decides each tool call individually: it judges, from the tool, its input, and the session content so far, whether the call is safe to execute or high-risk, and evaluates it to allow when judged safe and to deny when judged high-risk. A call the server cannot reach a judgement on evaluates to ask, or for some causes to deny, for example when the organization is out of credits or has reached a spend limit.

          - `allowed_domains: optional array of string`

          - `blocked_domains: optional array of string`

          - `user_location: optional BetaManagedAgentsUserLocation or null`

            Approximate user location for search result localization.

            - `type: "approximate"`

              Location precision. Only "approximate" is supported.

            - `city: optional string or null`

              City name.

              minLength: 1, maxLength: 255

            - `country: optional string or null`

              Two-letter ISO 3166-1 country code, uppercase.

              pattern: ^[A-Z]{2}$

            - `region: optional string or null`

              Region or state name.

              minLength: 1, maxLength: 255

            - `timezone: optional string or null`

              IANA timezone identifier, e.g. "America/Los_Angeles".

              minLength: 1, maxLength: 255

      - `default_config: BetaManagedAgentsAgentToolsetDefaultConfig`

        Resolved default configuration for agent tools.

        - `enabled: boolean`

        - `permission_policy: BetaManagedAgentsAlwaysAllowPolicy or BetaManagedAgentsAlwaysAskPolicy or BetaManagedAgentsAutoPolicy`

          Permission policy for tool execution.

          - `BetaManagedAgentsAlwaysAllowPolicy object`

            Tool calls are automatically approved without user confirmation.

          - `BetaManagedAgentsAlwaysAskPolicy object`

            Tool calls require user confirmation before execution.

          - `BetaManagedAgentsAutoPolicy object`

            The server decides each tool call individually: it judges, from the tool, its input, and the session content so far, whether the call is safe to execute or high-risk, and evaluates it to allow when judged safe and to deny when judged high-risk. A call the server cannot reach a judgement on evaluates to ask, or for some causes to deny, for example when the organization is out of credits or has reached a spend limit.

    - `BetaManagedAgentsMCPToolset object`

      - `type: "mcp_toolset"`

      - `configs: array of BetaManagedAgentsMCPToolConfig`

        - `enabled: boolean`

        - `name: string`

        - `permission_policy: BetaManagedAgentsAlwaysAllowPolicy or BetaManagedAgentsAlwaysAskPolicy or BetaManagedAgentsAutoPolicy`

          Permission policy for tool execution.

          - `BetaManagedAgentsAlwaysAllowPolicy object`

            Tool calls are automatically approved without user confirmation.

          - `BetaManagedAgentsAlwaysAskPolicy object`

            Tool calls require user confirmation before execution.

          - `BetaManagedAgentsAutoPolicy object`

            The server decides each tool call individually: it judges, from the tool, its input, and the session content so far, whether the call is safe to execute or high-risk, and evaluates it to allow when judged safe and to deny when judged high-risk. A call the server cannot reach a judgement on evaluates to ask, or for some causes to deny, for example when the organization is out of credits or has reached a spend limit.

      - `default_config: BetaManagedAgentsMCPToolsetDefaultConfig`

        Resolved default configuration for all tools from an MCP server.

        - `enabled: boolean`

        - `permission_policy: BetaManagedAgentsAlwaysAllowPolicy or BetaManagedAgentsAlwaysAskPolicy or BetaManagedAgentsAutoPolicy`

          Permission policy for tool execution.

          - `BetaManagedAgentsAlwaysAllowPolicy object`

            Tool calls are automatically approved without user confirmation.

          - `BetaManagedAgentsAlwaysAskPolicy object`

            Tool calls require user confirmation before execution.

          - `BetaManagedAgentsAutoPolicy object`

            The server decides each tool call individually: it judges, from the tool, its input, and the session content so far, whether the call is safe to execute or high-risk, and evaluates it to allow when judged safe and to deny when judged high-risk. A call the server cannot reach a judgement on evaluates to ask, or for some causes to deny, for example when the organization is out of credits or has reached a spend limit.

      - `mcp_server_name: string`

    - `BetaManagedAgentsCustomTool object`

      A custom tool as returned in API responses.

      - `type: "custom"`

      - `description: string`

      - `input_schema: BetaManagedAgentsCustomToolInputSchema`

        JSON Schema for custom tool input parameters.

        - `type: "object"`

        - `properties: optional map[unknown] or null`

        - `required: optional array of string or null`

      - `name: string`

      - `permission_policy: optional BetaManagedAgentsAlwaysAllowPolicy or BetaManagedAgentsAlwaysAskPolicy or BetaManagedAgentsAutoPolicy`

        Permission policy for this tool. Can be absent when none was set, which means always_allow.

        - `BetaManagedAgentsAlwaysAllowPolicy object`

          Tool calls are automatically approved without user confirmation.

        - `BetaManagedAgentsAlwaysAskPolicy object`

          Tool calls require user confirmation before execution.

        - `BetaManagedAgentsAutoPolicy object`

          The server decides each tool call individually: it judges, from the tool, its input, and the session content so far, whether the call is safe to execute or high-risk, and evaluates it to allow when judged safe and to deny when judged high-risk. A call the server cannot reach a judgement on evaluates to ask, or for some causes to deny, for example when the organization is out of credits or has reached a spend limit.

    - `BetaManagedAgentsMemoryToolset20261030 object`

      The memory toolset of an agent, with every default filled in.

      - `type: "memory_toolset_20261030"`

      - `configs: array of BetaManagedAgentsMemoryToolConfig`

        The entries the request sent, in its order. Empty if it sent none.

        - `type: BetaManagedAgentsMemoryToolName`

          The same value as `name`.

          - `"memory_list"`

          - `"memory_read"`

          - `"memory_search"`

          - `"memory_write"`

          - `"memory_str_replace"`

          - `"memory_append"`

          - `"memory_delete"`

        - `enabled: boolean`

        - `name: BetaManagedAgentsMemoryToolName`

          Memory tool identifier. `memory_list`, `memory_read` and `memory_search` read. `memory_write`, `memory_str_replace`, `memory_append` and `memory_delete` write.

        - `permission_policy: BetaManagedAgentsAlwaysAllowPolicy or BetaManagedAgentsAlwaysAskPolicy or BetaManagedAgentsAutoPolicy`

          Permission policy for tool execution.

          - `BetaManagedAgentsAlwaysAllowPolicy object`

            Tool calls are automatically approved without user confirmation.

          - `BetaManagedAgentsAlwaysAskPolicy object`

            Tool calls require user confirmation before execution.

          - `BetaManagedAgentsAutoPolicy object`

            The server decides each tool call individually: it judges, from the tool, its input, and the session content so far, whether the call is safe to execute or high-risk, and evaluates it to allow when judged safe and to deny when judged high-risk. A call the server cannot reach a judgement on evaluates to ask, or for some causes to deny, for example when the organization is out of credits or has reached a spend limit.

      - `default_config: BetaManagedAgentsAgentToolsetDefaultConfig`

        Resolved default configuration for agent tools.

  - `updated_at: string`

    When this version was written.

    format: date-time

  - `version: number`

    The agent's current version. Starts at 1 and increments when an update changes the agent.

    format: int32

  - `execution_identity: optional BetaManagedAgentsBedrockExecutionIdentity or null`

    The IAM role that a session of this agent can take when its create-session request names no role (see the text of `execution_identity` on create session), as an object: `{"type": "aws_role", "role_arn": "<role ARN>"}`. This field does not limit the roles of the agent's sessions: a create-session request can name another role. It is not the execution role of the session's sandbox. This field is null only for an agent that was stored with no role, which no request can create.

    - `BetaManagedAgentsAWSRoleExecutionIdentity object`

      An AWS IAM role principal as returned in API responses.

      - `type: "aws_role"`

      - `role_arn: string`

        The IAM role's ARN.

#### Example

```bash
curl https://bedrock.$AWS_REGION.amazonaws.com/anthropic/v1/agents/$AGENT_ID/archive \
    -X POST \
    -H 'anthropic-version: 2026-10-21' \
    -H 'anthropic-beta: managed-agents-2026-04-01' \
    --aws-sigv4 "aws:amz:$AWS_REGION:bedrock" \
    --user "$AWS_ACCESS_KEY_ID:$AWS_SECRET_ACCESS_KEY" \
    -H "x-amz-security-token: $AWS_SESSION_TOKEN"
```

##### Response (200)

```json
{
  "id": "agent_011CZkYpogX7uDKUyvBTophP",
  "archived_at": null,
  "created_at": "2026-03-15T10:00:00Z",
  "created_by": {
    "arn": "arn:aws:iam::111122223333:role/ExampleRole",
    "role_id": "AROAEXAMPLEID",
    "type": "role_actor"
  },
  "description": "A general-purpose starter agent.",
  "mcp_servers": [
    {
      "gateway_arn": "arn:aws:bedrock-agentcore:us-east-1:111122223333:gateway/example-gateway-a1b2c3d4e5",
      "name": "example-mcp",
      "type": "aws_agentcore_gateway"
    }
  ],
  "metadata": {
    "foo": "bar"
  },
  "model": {
    "id": "us.anthropic.claude-sonnet-5-5",
    "effort": {
      "type": "low"
    },
    "inference_geo": "inference_geo",
    "speed": "standard"
  },
  "multiagent": null,
  "name": "My First Agent",
  "resource_arn": null,
  "skills": [
    {
      "path": "/workspace/skills",
      "type": "sandbox_path"
    }
  ],
  "system": "You are a general-purpose agent that can research, write code, run commands, and use connected tools to complete the user's task end to end.",
  "tools": [
    {
      "configs": [],
      "default_config": {
        "enabled": true,
        "permission_policy": {
          "type": "always_ask"
        }
      },
      "type": "agent_toolset_20260401"
    },
    {
      "configs": [],
      "default_config": {
        "enabled": true,
        "permission_policy": {
          "type": "always_ask"
        }
      },
      "mcp_server_name": "example-mcp",
      "type": "mcp_toolset"
    }
  ],
  "type": "agent",
  "updated_at": "2026-03-15T10:00:00Z",
  "version": 1,
  "execution_identity": {
    "role_arn": "arn:aws:iam::111122223333:role/ExampleAgentRole",
    "type": "aws_role"
  }
}
```

## Bedrock › Agents › Versions

### List Agent Versions

**GET** `/anthropic/v1/agents/{agent_id}/versions`

List Agent Versions

#### Path parameters

- `agent_id: string`

  Agent ID to list versions for.

#### Query parameters

- `limit: optional number`

  Maximum results per page. Default 20, maximum 100.

  format: int32, maximum: 100

- `page: optional string`

  Opaque pagination cursor.

#### Headers

- `"anthropic-version": optional string`

  The version of the Claude API you want to use.

  Read more about versioning and our version history [here](https://platform.claude.com/docs/en/api/versioning?sdk=http).

- `"anthropic-beta": optional array of AnthropicBeta`

  This endpoint is in beta: requests must send `managed-agents-2026-04-01` in this header.

  - `string`

  - `"computer-use-2024-10-22"`

  - `"computer-use-2025-01-24"`

  - `"output-128k-2025-02-19"`

  - `"mcp-client-2025-04-04"`

  - `"mcp-client-2025-11-20"`

  - `"dev-full-thinking-2025-05-14"`

  - `"interleaved-thinking-2025-05-14"`

  - `"code-execution-2025-05-22"`

  - `"context-1m-2025-08-07"`

  - `"context-management-2025-06-27"`

  - `"model-context-window-exceeded-2025-08-26"`

  - `"fast-mode-2026-02-01"`

  - `"output-300k-2026-03-24"`

  - `"user-profiles-2026-03-24"`

  - `"user-profiles-2026-08-18"`

  - `"user-profiles-2026-09-04"`

  - `"advisor-tool-2026-03-01"`

  - `"managed-agents-2026-04-01"`

  - `"dreaming-2026-04-21"`

  - `"thinking-token-count-2026-05-13"`

  - `"server-side-fallback-2026-06-01"`

  - `"server-side-fallback-2026-07-01"`

  - `"fallback-credit-2026-06-01"`

  - `"fallback-credit-2026-07-01"`

  - `"agent-memory-2026-07-22"`

  - `"mid-conversation-tool-changes-2026-07-01"`

  - `"compact-2026-01-12"`

  - `"computer-use-2025-11-24"`

  - `"mcp-tunnels-2026-06-22"`

  - `"structured-outputs-2025-11-13"`

  - `"task-budgets-2026-03-13"`

  - `"thinking-display-updates-2026-08-18"`

  - `"mid-conversation-output-config-2026-07-01"`

  - `"thinking-binding-controls-2026-08-01"`

  - `"mid-conversation-system-clear-at-2026-08-21"`

  - `"compact-2026-09-04"`

  - `"inline-tools-2026-09-15"`

  - `"mcp-client-2026-09-15"`

  - `"ce-plugins-2026-09-01"`

  - `"spend-limit-reads-2026-09-26"`

  - `"telemetry-destinations-2026-08-11"`

  - `"webhooks-2026-10-07"`

  - `"admin-user-sign-out-2026-10-08"`

  - `"message-threads-2026-08-12"`

  - `"analytics-usage-cost-2026-08-24"`

  - `"experimental-claude-tag-2026-10-21"`

  - `"admin-ip-allowlist-2026-10-22"`

  - `"ce-claude-code-managed-settings-2026-10-06"`

  - `"ce-connectors-2026-09-16"`

  - `"ce-project-tags-2026-10-09"`

  - `"efs-2026-10-01"`

  - `"google-managed-data-controls-2026-09-01"`

  - `"mcp-client-2026-11-21"`

  - `"platform-efs-attestation-2026-11-05"`

  - `"resumption-2026-10-08"`

  - `"thinking-display-titles-2026-12-01"`

  - `"user-profiles-billing-2026-10-01"`

#### Returns

- `data: array of BetaManagedAgentsBedrockAgentListItem`

  Agent versions.

  - `type: "agent"`

  - `id: string`

    Unique identifier of the agent.

    pattern: ^agent_(local_)?01[1-9A-HJ-NP-Za-km-z]{22}$

  - `archived_at: string or null`

    When the agent was archived. Null if not archived.

    format: date-time

  - `created_at: string`

    When version 1 was created. The same on every version.

    format: date-time

  - `model: BetaManagedAgentsBedrockAgentListItemModel`

    Model the agent uses. A list returns only the model's `id`.

    - `id: BetaManagedAgentsModel`

      The model that will power your agent.

      See [models](https://docs.anthropic.com/en/docs/models-overview) for additional details and options.

      - `"claude-opus-5-6"`

        Powerful intelligence for coding, knowledge work, and long-running agents

      - `"claude-sonnet-5-6"`

        Efficient model for coding and agents

      - `"claude-fable-5-2"`

        Built for the most ambitious work in coding, enterprise workflows, and the sciences

      - `"claude-haiku-5-5"`

        Fastest model for high-volume, real-time tasks

      - `"claude-sonnet-5-5"`

        Efficient model for coding and agents

      - `"claude-opus-5-5"`

        Powerful intelligence for coding, knowledge work, and long-running agents

      - `"claude-fable-5-1"`

        Frontier intelligence for ambitious tasks across coding, scientific discovery, and enterprise workflows

      - `"claude-sonnet-5"`

        Efficient model for coding and agents

      - `"claude-fable-5"`

        Next generation of intelligence for the hardest knowledge work and coding problems

      - `"claude-opus-5"`

        Powerful intelligence for long-running agents and coding

      - `"claude-opus-4-8"`

        Powerful intelligence for long-running agents and coding

      - `"claude-opus-4-7"`

        Powerful intelligence for long-running agents and coding

      - `"claude-opus-4-6"`

        Powerful intelligence for long-running agents and coding

      - `"claude-sonnet-4-6"`

        Best combination of speed and intelligence

      - `"claude-haiku-4-5"`

      - `"claude-haiku-4-5-20251001"`

      - `"claude-opus-4-5"`

        **Deprecated**: Will reach end-of-life on January 22, 2027. Please migrate to claude-opus-5-5. Visit https://docs.anthropic.com/en/docs/resources/model-deprecations for more information.

        Powerful intelligence for long-running agents and coding

      - `"claude-opus-4-5-20251101"`

        **Deprecated**: Will reach end-of-life on January 22, 2027. Please migrate to claude-opus-5-5. Visit https://docs.anthropic.com/en/docs/resources/model-deprecations for more information.

        Powerful intelligence for long-running agents and coding

      - `string`

  - `name: string`

    Human-readable name of the agent.

  - `resource_arn: string or null`

    ARN of the agent itself, not of an IAM role. It never changes. Null for an agent that was created without one.

    maxLength: 512

  - `updated_at: string`

    When this version was written.

    format: date-time

  - `version: number`

    The version of the agent that this item shows. In the list of agents, it is the agent's current version. In the list of an agent's versions, each item shows a different version. Starts at 1 and increments when an update changes the agent.

    format: int32

- `next_page: optional string or null`

  Opaque cursor for the next page. Null or omitted when there are no more results.

  pattern: ^page_[A-Za-z0-9_-]+$

#### Example

```bash
curl https://bedrock.$AWS_REGION.amazonaws.com/anthropic/v1/agents/$AGENT_ID/versions \
    -H 'anthropic-version: 2026-10-21' \
    -H 'anthropic-beta: managed-agents-2026-04-01' \
    --aws-sigv4 "aws:amz:$AWS_REGION:bedrock" \
    --user "$AWS_ACCESS_KEY_ID:$AWS_SECRET_ACCESS_KEY" \
    -H "x-amz-security-token: $AWS_SESSION_TOKEN"
```

##### Response (200)

```json
{
  "data": [
    {
      "id": "agent_011CZkYpogX7uDKUyvBTophP",
      "archived_at": null,
      "created_at": "2026-03-15T10:00:00Z",
      "model": {
        "id": "us.anthropic.claude-sonnet-5-5"
      },
      "name": "My First Agent",
      "resource_arn": null,
      "type": "agent",
      "updated_at": "2026-03-15T10:00:00Z",
      "version": 1
    }
  ],
  "next_page": "page_N"
}
```

## Bedrock › Sessions

To set up the client, see [Claude Managed Agents for Amazon Bedrock](https://platform.claude.com/docs/en/managed-agents/amazon-bedrock?sdk=http).

### Create Session

**POST** `/anthropic/v1/sessions`

Creates a session. In a session that has an `s3_mount` or `s3_object` resource, a request with `initial_events` tries to start the sandbox and does not wait for it: if the sandbox does not start, the session is still created. In such a session, `session.error` events report a failed mount or copy, or a `working_directory` that cannot be created, and can report other causes. Messages the session accepted in `initial_events` are kept if the sandbox does not start, so do not send them again. In a session with no S3 resource and no S3 skills folder, a request with `initial_events` can wait for the sandbox and fail if it does not start.

#### Headers

- `"anthropic-version": optional string`

  The version of the Claude API you want to use.

  Read more about versioning and our version history [here](https://platform.claude.com/docs/en/api/versioning?sdk=http).

- `"anthropic-beta": optional array of AnthropicBeta`

  This endpoint is in beta: requests must send `managed-agents-2026-04-01` in this header.

  - `string`

  - `"computer-use-2024-10-22"`

  - `"computer-use-2025-01-24"`

  - `"output-128k-2025-02-19"`

  - `"mcp-client-2025-04-04"`

  - `"mcp-client-2025-11-20"`

  - `"dev-full-thinking-2025-05-14"`

  - `"interleaved-thinking-2025-05-14"`

  - `"code-execution-2025-05-22"`

  - `"context-1m-2025-08-07"`

  - `"context-management-2025-06-27"`

  - `"model-context-window-exceeded-2025-08-26"`

  - `"fast-mode-2026-02-01"`

  - `"output-300k-2026-03-24"`

  - `"user-profiles-2026-03-24"`

  - `"user-profiles-2026-08-18"`

  - `"user-profiles-2026-09-04"`

  - `"advisor-tool-2026-03-01"`

  - `"managed-agents-2026-04-01"`

  - `"dreaming-2026-04-21"`

  - `"thinking-token-count-2026-05-13"`

  - `"server-side-fallback-2026-06-01"`

  - `"server-side-fallback-2026-07-01"`

  - `"fallback-credit-2026-06-01"`

  - `"fallback-credit-2026-07-01"`

  - `"agent-memory-2026-07-22"`

  - `"mid-conversation-tool-changes-2026-07-01"`

  - `"compact-2026-01-12"`

  - `"computer-use-2025-11-24"`

  - `"mcp-tunnels-2026-06-22"`

  - `"structured-outputs-2025-11-13"`

  - `"task-budgets-2026-03-13"`

  - `"thinking-display-updates-2026-08-18"`

  - `"mid-conversation-output-config-2026-07-01"`

  - `"thinking-binding-controls-2026-08-01"`

  - `"mid-conversation-system-clear-at-2026-08-21"`

  - `"compact-2026-09-04"`

  - `"inline-tools-2026-09-15"`

  - `"mcp-client-2026-09-15"`

  - `"ce-plugins-2026-09-01"`

  - `"spend-limit-reads-2026-09-26"`

  - `"telemetry-destinations-2026-08-11"`

  - `"webhooks-2026-10-07"`

  - `"admin-user-sign-out-2026-10-08"`

  - `"message-threads-2026-08-12"`

  - `"analytics-usage-cost-2026-08-24"`

  - `"experimental-claude-tag-2026-10-21"`

  - `"admin-ip-allowlist-2026-10-22"`

  - `"ce-claude-code-managed-settings-2026-10-06"`

  - `"ce-connectors-2026-09-16"`

  - `"ce-project-tags-2026-10-09"`

  - `"efs-2026-10-01"`

  - `"google-managed-data-controls-2026-09-01"`

  - `"mcp-client-2026-11-21"`

  - `"platform-efs-attestation-2026-11-05"`

  - `"resumption-2026-10-08"`

  - `"thinking-display-titles-2026-12-01"`

  - `"user-profiles-billing-2026-10-01"`

#### Body parameters

- `agent: string or BetaManagedAgentsAgentParams or BetaManagedAgentsBedrockAgentWithOverridesParams`

  Agent identifier. Accepts the `agent` ID string, which pins the latest version for the session, or an `agent` object with both id and version specified.

  - `string`

  - `BetaManagedAgentsAgentParams object`

    Specification for an Agent. Provide a specific `version` or use the short-form `agent="agent_id"` for the most recent version

    - `type: "agent"`

    - `id: string`

      The `agent` ID.

      minLength: 1, maxLength: 128

    - `version: optional number`

      The specific `agent` version to use. Omit to use the latest version. Must be at least 1 if specified.

      format: int32

  - `BetaManagedAgentsBedrockAgentWithOverridesParams object`

    Reference to an `agent` plus optional configuration overrides. Each provided field replaces the agent's value for this session; the agent resource is unchanged.

    - `type: "agent_with_overrides"`

    - `id: string`

      The `agent` ID.

    - `mcp_servers: optional array of BetaManagedAgentsGatewayMCPServerParams or null`

      Replacement MCP server list. Full replacement: the provided array becomes the MCP servers. Send an empty array or null to clear; omit to preserve the agent's servers. Maximum 20.

      - `BetaManagedAgentsAWSAgentCoreGatewayMCPServerParams object`

        MCP server connection through an Amazon Bedrock AgentCore gateway.

        - `type: "aws_agentcore_gateway"`

        - `gateway_arn: string`

          ARN of the gateway. Each server of an agent names a different gateway.

          minLength: 1, maxLength: 2048, pattern: ^arn:aws:bedrock-agentcore:[a-z]{2}(-[a-z]+)+-[0-9]:[0-9]{12}:gateway/([0-9a-z]-?){1,48}-[0-9a-z]{10}$

        - `name: string`

          Unique name for this server, referenced by mcp_toolset configurations. 1-255 characters.

          minLength: 1, maxLength: 255

    - `model: optional string or BetaManagedAgentsBedrockModelConfigParams`

      Replacement model. Amazon Bedrock takes an inference profile ID, such as `us.anthropic.claude-sonnet-5-5`. The prefix of the ID, such as `us.`, `eu.` or `global.`, decides where the model runs. Amazon Bedrock refuses these with a 400 error: a Claude model name (`claude-sonnet-5-5`), an ID with no geography prefix (`anthropic.claude-sonnet-5-5`) and an inference profile ARN. Send the inference profile ID as a string, or as `id` in an object. Omit to use the agent's model.

      - `string`

      - `BetaManagedAgentsBedrockModelConfigParams object`

        An object that defines additional configuration control over model use

        - `id: string`

          The inference profile ID of the model, such as `us.anthropic.claude-sonnet-5-5`.

          minLength: 1, maxLength: 256

        - `effort: optional "low" or "medium" or "high" or 2 more or BetaManagedAgentsEffortLow or BetaManagedAgentsEffortMedium or 3 more or null`

          How hard Claude works on each inference call. Accepts a bare level string (`"high"`) or `{"type": "high"}`. When omitted, the model's default level applies, if the model has one. An agent update that omits it and sends the stored model ID keeps the stored level, if the model still accepts that level.

          - `"low"`

            Low effort. Favors latency over reasoning depth.

          - `"medium"`

            Medium effort. Balances latency and reasoning depth.

          - `"high"`

            High effort. Favors reasoning depth.

          - `"xhigh"`

            Extra-high effort. Not all models accept this level.

          - `"max"`

            Maximum effort. Favors reasoning depth over latency.

          - `BetaManagedAgentsEffortLow object`

            Low effort. Favors latency over reasoning depth.

            - `type: "low"`

          - `BetaManagedAgentsEffortMedium object`

            Medium effort. Balances latency and reasoning depth.

            - `type: "medium"`

          - `BetaManagedAgentsEffortHigh object`

            High effort. Favors reasoning depth.

            - `type: "high"`

          - `BetaManagedAgentsEffortXHigh object`

            Extra-high effort. Not all models accept this level.

            - `type: "xhigh"`

          - `BetaManagedAgentsEffortMax object`

            Maximum effort. Favors reasoning depth over latency.

            - `type: "max"`

    - `skills: optional array of BetaManagedAgentsSandboxSkillParams or null`

      Replacement list of skills folders. Full replacement: the provided array becomes the skills. Send an empty array or null to clear; omit to preserve the agent's skills. Maximum 20.

      - `BetaManagedAgentsSandboxPathSkillParams object`

        A folder in the session's sandbox that contains skills. The session's agent must have the `read` tool enabled.

        - `type: "sandbox_path"`

        - `path: string`

          Absolute path of the folder. Up to 1024 printable ASCII characters, with no ".." segment and no template variable. Not `/mnt/memory` or anything under it, because sessions write there.

          minLength: 1, maxLength: 1024, pattern: ^/[\x20-\x7E]*$

      - `BetaManagedAgentsS3MountSkillParams object`

        An S3 folder that contains skills. It is mounted read-only at `mount_path` each time the session's sandbox starts. If S3 folders and files are not turned on for your account, any request that names this entry fails with a 400 error: ask your AWS contact. The session's `environment_id` must name an AgentCore Runtime on platform version V2, or an endpoint of one, and that runtime's image must be able to mount S3 folders (the Claude Managed Agents for Amazon Bedrock guide shows how to build one). Otherwise the create-session request fails with a 400 error, or every start of the sandbox fails with `s3_mount_error`. The session's agent must have the `read` tool enabled. The sandbox's execution role must be able to list and read the folder. That role is not the one in `execution_identity`.

        - `type: "s3_mount"`

        - `mount_path: string`

          Where the folder is mounted in the sandbox: a path under `/mnt/` of letters, digits, `.`, `_`, `-` and `/`, with no empty, "." or ".." segment and no trailing `/`. Up to 1024 characters, and up to 255 characters in each segment. A segment is the text between two `/`, or the text after the last `/`. Not `/mnt/workspace`, `/mnt/memory`, or anything under either.

          maxLength: 1024, pattern: ^/mnt(/[A-Za-z0-9._-]+)+$

        - `region: string`

          AWS Region of the bucket, such as `us-east-1`.

          minLength: 1, maxLength: 32, pattern: ^[a-z]{2}(-[a-z]+)+-[0-9]+$

        - `s3_uri: string`

          The S3 folder, as `s3://bucket/folder/` with one or more folder names. Up to 1024 characters, with any `{session_id}` filled in. The bucket must be a general purpose bucket. Use the bucket's name, not an access point alias. A folder name can be the template variable `{session_id}`. Send those characters as written: the service replaces them with each session's own ID when that session is created.

          maxLength: 1024, pattern: ^s3://[a-z0-9][a-z0-9.-]{1,61}[a-z0-9](/(\{session_id\}|[A-Za-z0-9][A-Za-z0-9._-]{0,254}))+/?$

    - `system: optional string or null`

      Replacement system prompt. Up to 100,000 characters. Set to null to clear the agent's system prompt; omit to preserve it.

      maxLength: 100000

    - `tools: optional array of BetaManagedAgentsBedrockAgentToolParams or null`

      Replacement tool list. Full replacement: the provided array becomes the tool configuration. Send an empty array or null to clear; omit to preserve the agent's tools. Maximum 256. `web_fetch` and `web_search` are not supported on Amazon Bedrock: a `configs` entry that names either fails with a 400 error.

      - `BetaManagedAgentsAgentToolset20260401Params object`

        Configuration for built-in agent tools. Use this to enable or disable groups of tools available to the agent.

        - `type: "agent_toolset_20260401"`

        - `configs: optional array of BetaManagedAgentsAgentToolConfigParams`

          Per-tool configuration overrides.

          - `BetaManagedAgentsBashToolConfigParams object`

            Configuration override for the bash tool.

            - `type: optional "bash"`

            - `name: "bash"`

              Must be "bash".

            - `enabled: optional boolean or null`

              Whether this tool is enabled and available to Claude. Overrides the default_config setting.

            - `permission_policy: optional BetaManagedAgentsAlwaysAllowPolicy or BetaManagedAgentsAlwaysAskPolicy or BetaManagedAgentsAutoPolicy or null`

              Permission policy for this tool. Controls whether tool calls are auto-approved or require confirmation.

              - `BetaManagedAgentsAlwaysAllowPolicy object`

                Tool calls are automatically approved without user confirmation.

                - `type: "always_allow"`

              - `BetaManagedAgentsAlwaysAskPolicy object`

                Tool calls require user confirmation before execution.

                - `type: "always_ask"`

              - `BetaManagedAgentsAutoPolicy object`

                The server decides each tool call individually: it judges, from the tool, its input, and the session content so far, whether the call is safe to execute or high-risk, and evaluates it to allow when judged safe and to deny when judged high-risk. A call the server cannot reach a judgement on evaluates to ask, or for some causes to deny, for example when the organization is out of credits or has reached a spend limit.

                - `type: "auto"`

          - `BetaManagedAgentsEditToolConfigParams object`

            Configuration override for the edit tool.

            - `type: optional "edit"`

            - `name: "edit"`

              Must be "edit".

            - `enabled: optional boolean or null`

              Whether this tool is enabled and available to Claude. Overrides the default_config setting.

            - `permission_policy: optional BetaManagedAgentsAlwaysAllowPolicy or BetaManagedAgentsAlwaysAskPolicy or BetaManagedAgentsAutoPolicy or null`

              Permission policy for this tool. Controls whether tool calls are auto-approved or require confirmation.

              - `BetaManagedAgentsAlwaysAllowPolicy object`

                Tool calls are automatically approved without user confirmation.

              - `BetaManagedAgentsAlwaysAskPolicy object`

                Tool calls require user confirmation before execution.

              - `BetaManagedAgentsAutoPolicy object`

                The server decides each tool call individually: it judges, from the tool, its input, and the session content so far, whether the call is safe to execute or high-risk, and evaluates it to allow when judged safe and to deny when judged high-risk. A call the server cannot reach a judgement on evaluates to ask, or for some causes to deny, for example when the organization is out of credits or has reached a spend limit.

          - `BetaManagedAgentsReadToolConfigParams object`

            Configuration override for the read tool.

            - `type: optional "read"`

            - `name: "read"`

              Must be "read".

            - `enabled: optional boolean or null`

              Whether this tool is enabled and available to Claude. Overrides the default_config setting.

            - `permission_policy: optional BetaManagedAgentsAlwaysAllowPolicy or BetaManagedAgentsAlwaysAskPolicy or BetaManagedAgentsAutoPolicy or null`

              Permission policy for this tool. Controls whether tool calls are auto-approved or require confirmation.

              - `BetaManagedAgentsAlwaysAllowPolicy object`

                Tool calls are automatically approved without user confirmation.

              - `BetaManagedAgentsAlwaysAskPolicy object`

                Tool calls require user confirmation before execution.

              - `BetaManagedAgentsAutoPolicy object`

                The server decides each tool call individually: it judges, from the tool, its input, and the session content so far, whether the call is safe to execute or high-risk, and evaluates it to allow when judged safe and to deny when judged high-risk. A call the server cannot reach a judgement on evaluates to ask, or for some causes to deny, for example when the organization is out of credits or has reached a spend limit.

          - `BetaManagedAgentsWriteToolConfigParams object`

            Configuration override for the write tool.

            - `type: optional "write"`

            - `name: "write"`

              Must be "write".

            - `enabled: optional boolean or null`

              Whether this tool is enabled and available to Claude. Overrides the default_config setting.

            - `permission_policy: optional BetaManagedAgentsAlwaysAllowPolicy or BetaManagedAgentsAlwaysAskPolicy or BetaManagedAgentsAutoPolicy or null`

              Permission policy for this tool. Controls whether tool calls are auto-approved or require confirmation.

              - `BetaManagedAgentsAlwaysAllowPolicy object`

                Tool calls are automatically approved without user confirmation.

              - `BetaManagedAgentsAlwaysAskPolicy object`

                Tool calls require user confirmation before execution.

              - `BetaManagedAgentsAutoPolicy object`

                The server decides each tool call individually: it judges, from the tool, its input, and the session content so far, whether the call is safe to execute or high-risk, and evaluates it to allow when judged safe and to deny when judged high-risk. A call the server cannot reach a judgement on evaluates to ask, or for some causes to deny, for example when the organization is out of credits or has reached a spend limit.

          - `BetaManagedAgentsGlobToolConfigParams object`

            Configuration override for the glob tool.

            - `type: optional "glob"`

            - `name: "glob"`

              Must be "glob".

            - `enabled: optional boolean or null`

              Whether this tool is enabled and available to Claude. Overrides the default_config setting.

            - `permission_policy: optional BetaManagedAgentsAlwaysAllowPolicy or BetaManagedAgentsAlwaysAskPolicy or BetaManagedAgentsAutoPolicy or null`

              Permission policy for this tool. Controls whether tool calls are auto-approved or require confirmation.

              - `BetaManagedAgentsAlwaysAllowPolicy object`

                Tool calls are automatically approved without user confirmation.

              - `BetaManagedAgentsAlwaysAskPolicy object`

                Tool calls require user confirmation before execution.

              - `BetaManagedAgentsAutoPolicy object`

                The server decides each tool call individually: it judges, from the tool, its input, and the session content so far, whether the call is safe to execute or high-risk, and evaluates it to allow when judged safe and to deny when judged high-risk. A call the server cannot reach a judgement on evaluates to ask, or for some causes to deny, for example when the organization is out of credits or has reached a spend limit.

          - `BetaManagedAgentsGrepToolConfigParams object`

            Configuration override for the grep tool.

            - `type: optional "grep"`

            - `name: "grep"`

              Must be "grep".

            - `enabled: optional boolean or null`

              Whether this tool is enabled and available to Claude. Overrides the default_config setting.

            - `permission_policy: optional BetaManagedAgentsAlwaysAllowPolicy or BetaManagedAgentsAlwaysAskPolicy or BetaManagedAgentsAutoPolicy or null`

              Permission policy for this tool. Controls whether tool calls are auto-approved or require confirmation.

              - `BetaManagedAgentsAlwaysAllowPolicy object`

                Tool calls are automatically approved without user confirmation.

              - `BetaManagedAgentsAlwaysAskPolicy object`

                Tool calls require user confirmation before execution.

              - `BetaManagedAgentsAutoPolicy object`

                The server decides each tool call individually: it judges, from the tool, its input, and the session content so far, whether the call is safe to execute or high-risk, and evaluates it to allow when judged safe and to deny when judged high-risk. A call the server cannot reach a judgement on evaluates to ask, or for some causes to deny, for example when the organization is out of credits or has reached a spend limit.

          - `BetaManagedAgentsWebFetchToolConfigParams object`

            Configuration override for the web_fetch tool.

            - `type: optional "web_fetch"`

            - `name: "web_fetch"`

              Must be "web_fetch".

            - `allowed_domains: optional array of string`

              Only fetch URLs whose host is one of these domains or a subdomain of one. Each entry is a plain hostname like "docs.example.com" (no scheme, port, or path). At most 64 entries; an empty list is rejected (omit the field instead). Cannot be combined with blocked_domains.

            - `blocked_domains: optional array of string`

              Never fetch URLs whose host is one of these domains or a subdomain of one. Each entry is a plain hostname like "ads.example.com" (no scheme, port, or path). At most 64 entries; an empty list is rejected (omit the field instead). Cannot be combined with allowed_domains.

            - `enabled: optional boolean or null`

              Whether this tool is enabled and available to Claude. Overrides the default_config setting.

            - `max_content_tokens: optional number or null`

              Maximum number of tokens of fetched text content to include in context per call. Does not apply to binary content such as PDFs.

              format: int32

            - `permission_policy: optional BetaManagedAgentsAlwaysAllowPolicy or BetaManagedAgentsAlwaysAskPolicy or BetaManagedAgentsAutoPolicy or null`

              Permission policy for this tool. Controls whether tool calls are auto-approved or require confirmation.

              - `BetaManagedAgentsAlwaysAllowPolicy object`

                Tool calls are automatically approved without user confirmation.

              - `BetaManagedAgentsAlwaysAskPolicy object`

                Tool calls require user confirmation before execution.

              - `BetaManagedAgentsAutoPolicy object`

                The server decides each tool call individually: it judges, from the tool, its input, and the session content so far, whether the call is safe to execute or high-risk, and evaluates it to allow when judged safe and to deny when judged high-risk. A call the server cannot reach a judgement on evaluates to ask, or for some causes to deny, for example when the organization is out of credits or has reached a spend limit.

            - `url_sources: optional BetaManagedAgentsWebFetchURLSourcesParams or null`

              Which sources contribute URLs the tool may fetch. Omit to allow every source.

              - `client_tool_results: optional BetaManagedAgentsWebFetchURLSourceToolFilterParams or null`

                Which custom tools' results contribute URLs that may be fetched: "all" (the default), "none", or an only or except list. Each name in a list must be a custom tool in the same tools array.

                - `BetaManagedAgentsWebFetchURLSourceShorthand = "all" or "none"`

                  String form of a url_sources value that has no field other than its type: "all" means {"type": "all"} and "none" means {"type": "none"}.

                  - `"all"`

                  - `"none"`

                - `BetaManagedAgentsWebFetchURLSourceToolFilter = BetaManagedAgentsWebFetchURLSourceAll or BetaManagedAgentsWebFetchURLSourceNone or BetaManagedAgentsWebFetchURLSourceOnly or BetaManagedAgentsWebFetchURLSourceExcept`

                  Which tools' results contribute URLs that may be fetched.

                  - `BetaManagedAgentsWebFetchURLSourceAll object`

                    Every URL from this source may be fetched. This is the default.

                    - `type: "all"`

                  - `BetaManagedAgentsWebFetchURLSourceNone object`

                    This source contributes no URLs that may be fetched.

                    - `type: "none"`

                  - `BetaManagedAgentsWebFetchURLSourceOnly object`

                    Only the named tools' results contribute URLs that may be fetched.

                    - `type: "only"`

                    - `tools: array of BetaManagedAgentsWebFetchURLSourceToolReference`

                      The tools whose results contribute. Between 1 and 128 entries, each with a different name. An empty list is rejected; use "none" to allow no tool's results.

                      - `type: "tool_reference"`

                        Must be "tool_reference".

                      - `name: string`

                        Name of the tool. Compared exactly, so upper and lower case letters are different.

                        minLength: 1, maxLength: 128

                  - `BetaManagedAgentsWebFetchURLSourceExcept object`

                    Every tool's results contribute URLs that may be fetched, except the named tools' results.

                    - `type: "except"`

                    - `tools: array of BetaManagedAgentsWebFetchURLSourceToolReference`

                      The tools whose results do not contribute. Between 1 and 128 entries, each with a different name. An empty list is rejected; use "all" to leave out no tool's results.

                      - `type: "tool_reference"`

                        Must be "tool_reference".

                      - `name: string`

                        Name of the tool. Compared exactly, so upper and lower case letters are different.

                        minLength: 1, maxLength: 128

              - `server_tool_results: optional BetaManagedAgentsWebFetchURLSourceToolFilterParams or null`

                Which of the web_search and web_fetch tools' results contribute URLs that may be fetched: "all" (the default), "none", or an only or except list. Each name in a list must be "web_search" or "web_fetch".

              - `user_input: optional BetaManagedAgentsWebFetchURLSourceUserInputParams or null`

                Whether URLs in the text of user messages may be fetched: "all" (the default) or "none".

                - `BetaManagedAgentsWebFetchURLSourceShorthand = "all" or "none"`

                  String form of a url_sources value that has no field other than its type: "all" means {"type": "all"} and "none" means {"type": "none"}.

                - `BetaManagedAgentsWebFetchURLSourceUserInput = BetaManagedAgentsWebFetchURLSourceAll or BetaManagedAgentsWebFetchURLSourceNone`

                  Whether URLs in the text of user messages may be fetched.

                  - `BetaManagedAgentsWebFetchURLSourceAll object`

                    Every URL from this source may be fetched. This is the default.

                  - `BetaManagedAgentsWebFetchURLSourceNone object`

                    This source contributes no URLs that may be fetched.

          - `BetaManagedAgentsWebSearchToolConfigParams object`

            Configuration override for the web_search tool.

            - `type: optional "web_search"`

            - `name: "web_search"`

              Must be "web_search".

            - `allowed_domains: optional array of string`

              Only return search results whose host is one of these domains or a subdomain of one. Each entry is a plain hostname like "docs.example.com" (no scheme or port; an optional path suffix is accepted). At most 64 entries; an empty list is rejected (omit the field instead). Cannot be combined with blocked_domains.

            - `blocked_domains: optional array of string`

              Never return search results whose host is one of these domains or a subdomain of one. Each entry is a plain hostname like "ads.example.com" (no scheme or port; an optional path suffix is accepted). At most 64 entries; an empty list is rejected (omit the field instead). Cannot be combined with allowed_domains.

            - `enabled: optional boolean or null`

              Whether this tool is enabled and available to Claude. Overrides the default_config setting.

            - `permission_policy: optional BetaManagedAgentsAlwaysAllowPolicy or BetaManagedAgentsAlwaysAskPolicy or BetaManagedAgentsAutoPolicy or null`

              Permission policy for this tool. Controls whether tool calls are auto-approved or require confirmation.

              - `BetaManagedAgentsAlwaysAllowPolicy object`

                Tool calls are automatically approved without user confirmation.

              - `BetaManagedAgentsAlwaysAskPolicy object`

                Tool calls require user confirmation before execution.

              - `BetaManagedAgentsAutoPolicy object`

                The server decides each tool call individually: it judges, from the tool, its input, and the session content so far, whether the call is safe to execute or high-risk, and evaluates it to allow when judged safe and to deny when judged high-risk. A call the server cannot reach a judgement on evaluates to ask, or for some causes to deny, for example when the organization is out of credits or has reached a spend limit.

            - `user_location: optional BetaManagedAgentsUserLocation or null`

              Approximate user location for search result localization.

              - `type: "approximate"`

                Location precision. Only "approximate" is supported.

              - `city: optional string or null`

                City name.

                minLength: 1, maxLength: 255

              - `country: optional string or null`

                Two-letter ISO 3166-1 country code, uppercase.

                pattern: ^[A-Z]{2}$

              - `region: optional string or null`

                Region or state name.

                minLength: 1, maxLength: 255

              - `timezone: optional string or null`

                IANA timezone identifier, e.g. "America/Los_Angeles".

                minLength: 1, maxLength: 255

        - `default_config: optional BetaManagedAgentsAgentToolsetDefaultConfigParams or null`

          Default configuration applied to all tools in this set.

          - `enabled: optional boolean or null`

            Whether tools are enabled and available to Claude by default. Defaults to true if not specified.

          - `permission_policy: optional BetaManagedAgentsAlwaysAllowPolicy or BetaManagedAgentsAlwaysAskPolicy or BetaManagedAgentsAutoPolicy or null`

            Default permission policy for tools. Controls whether tool calls are auto-approved or require confirmation.

            - `BetaManagedAgentsAlwaysAllowPolicy object`

              Tool calls are automatically approved without user confirmation.

            - `BetaManagedAgentsAlwaysAskPolicy object`

              Tool calls require user confirmation before execution.

            - `BetaManagedAgentsAutoPolicy object`

              The server decides each tool call individually: it judges, from the tool, its input, and the session content so far, whether the call is safe to execute or high-risk, and evaluates it to allow when judged safe and to deny when judged high-risk. A call the server cannot reach a judgement on evaluates to ask, or for some causes to deny, for example when the organization is out of credits or has reached a spend limit.

      - `BetaManagedAgentsMCPToolsetParams object`

        Configuration for tools from an MCP server defined in `mcp_servers`.

        - `type: "mcp_toolset"`

        - `mcp_server_name: string`

          Name of the MCP server. Must match a server name from the mcp_servers array. 1-255 characters.

          minLength: 1, maxLength: 255

        - `configs: optional array of BetaManagedAgentsMCPToolConfigParams`

          Per-tool configuration overrides.

          - `name: string`

            Name of the MCP tool to configure. 1-128 characters.

            minLength: 1, maxLength: 128

          - `enabled: optional boolean or null`

            Whether this tool is enabled. Overrides the `default_config` setting.

          - `permission_policy: optional BetaManagedAgentsAlwaysAllowPolicy or BetaManagedAgentsAlwaysAskPolicy or BetaManagedAgentsAutoPolicy or null`

            Permission policy for this tool. Overrides the `default_config` setting.

            - `BetaManagedAgentsAlwaysAllowPolicy object`

              Tool calls are automatically approved without user confirmation.

            - `BetaManagedAgentsAlwaysAskPolicy object`

              Tool calls require user confirmation before execution.

            - `BetaManagedAgentsAutoPolicy object`

              The server decides each tool call individually: it judges, from the tool, its input, and the session content so far, whether the call is safe to execute or high-risk, and evaluates it to allow when judged safe and to deny when judged high-risk. A call the server cannot reach a judgement on evaluates to ask, or for some causes to deny, for example when the organization is out of credits or has reached a spend limit.

        - `default_config: optional BetaManagedAgentsMCPToolsetDefaultConfigParams or null`

          Default configuration for all tools from this server.

          - `enabled: optional boolean or null`

            Whether tools are enabled by default. Defaults to true if not specified.

          - `permission_policy: optional BetaManagedAgentsAlwaysAllowPolicy or BetaManagedAgentsAlwaysAskPolicy or BetaManagedAgentsAutoPolicy or null`

            Default permission policy for tools from this server.

            - `BetaManagedAgentsAlwaysAllowPolicy object`

              Tool calls are automatically approved without user confirmation.

            - `BetaManagedAgentsAlwaysAskPolicy object`

              Tool calls require user confirmation before execution.

            - `BetaManagedAgentsAutoPolicy object`

              The server decides each tool call individually: it judges, from the tool, its input, and the session content so far, whether the call is safe to execute or high-risk, and evaluates it to allow when judged safe and to deny when judged high-risk. A call the server cannot reach a judgement on evaluates to ask, or for some causes to deny, for example when the organization is out of credits or has reached a spend limit.

      - `BetaManagedAgentsCustomToolParams object`

        A custom tool that the API client runs rather than the agent. Calls reach the client as `agent.custom_tool_use` events, and each event says what the client does next. The tool's `permission_policy` sets how the server decides each call: it allows the call (`always_allow`), asks for a `user.tool_confirmation` first (`always_ask`), or judges each call and can allow it, ask or refuse it (`auto`).

        - `type: "custom"`

        - `description: string`

          Description of what the tool does, shown to the agent to help it decide when to use the tool.

          minLength: 1

        - `input_schema: BetaManagedAgentsCustomToolInputSchema`

          JSON Schema defining the expected input parameters for the tool.

          - `type: "object"`

          - `properties: optional map[unknown] or null`

          - `required: optional array of string or null`

        - `name: string`

          Unique name for the tool. 1-128 characters; letters, digits, underscores, and hyphens.

          minLength: 1, maxLength: 128, pattern: ^[a-zA-Z0-9_-]{1,128}$

        - `permission_policy: optional BetaManagedAgentsAlwaysAllowPolicy or BetaManagedAgentsAlwaysAskPolicy or BetaManagedAgentsAutoPolicy or null`

          Permission policy for this tool, evaluated by the server for each call. The decision is in `evaluated_permission` on the call's `agent.custom_tool_use` event. On allow the client runs the tool and sends `user.custom_tool_result`. On ask the client first answers with `user.tool_confirmation` naming the event id and, if it allowed the call, runs the tool and sends `user.custom_tool_result` for the same id. On deny the client does not run the tool: the server closes the call with an error result itself, any result the client sends for that id has no effect, and the agent continues. Defaults to always_allow.

          - `BetaManagedAgentsAlwaysAllowPolicy object`

            Tool calls are automatically approved without user confirmation.

          - `BetaManagedAgentsAlwaysAskPolicy object`

            Tool calls require user confirmation before execution.

          - `BetaManagedAgentsAutoPolicy object`

            The server decides each tool call individually: it judges, from the tool, its input, and the session content so far, whether the call is safe to execute or high-risk, and evaluates it to allow when judged safe and to deny when judged high-risk. A call the server cannot reach a judgement on evaluates to ask, or for some causes to deny, for example when the organization is out of credits or has reached a spend limit.

      - `BetaManagedAgentsMemoryToolset20261030Params object`

        Gives an agent the memory tools, through which it reads and writes the memory stores attached to its session. An entry with `type` alone enables every memory tool with `always_allow`.

        A thread is offered a memory tool only if its own agent's entry enables it and the session has a `memory_store` resource. A writing tool also needs a store attached `read_write`.

        - `type: "memory_toolset_20261030"`

        - `configs: optional array of BetaManagedAgentsMemoryToolConfigParams or null`

          Per-tool configuration overrides. Null is treated as an empty array.

          - `type: optional BetaManagedAgentsMemoryToolName`

            Optional. Must equal `name`.

            - `"memory_list"`

            - `"memory_read"`

            - `"memory_search"`

            - `"memory_write"`

            - `"memory_str_replace"`

            - `"memory_append"`

            - `"memory_delete"`

          - `name: BetaManagedAgentsMemoryToolName`

            The memory tool this entry configures. At most one entry per tool.

          - `enabled: optional boolean or null`

            Whether this tool is enabled and available to Claude. Overrides the default_config setting.

          - `permission_policy: optional BetaManagedAgentsAlwaysAllowPolicy or BetaManagedAgentsAlwaysAskPolicy or BetaManagedAgentsAutoPolicy or null`

            Permission policy for this tool. Overrides the default_config setting.

            - `BetaManagedAgentsAlwaysAllowPolicy object`

              Tool calls are automatically approved without user confirmation.

            - `BetaManagedAgentsAlwaysAskPolicy object`

              Tool calls require user confirmation before execution.

            - `BetaManagedAgentsAutoPolicy object`

              The server decides each tool call individually: it judges, from the tool, its input, and the session content so far, whether the call is safe to execute or high-risk, and evaluates it to allow when judged safe and to deny when judged high-risk. A call the server cannot reach a judgement on evaluates to ask, or for some causes to deny, for example when the organization is out of credits or has reached a spend limit.

        - `default_config: optional BetaManagedAgentsAgentToolsetDefaultConfigParams or null`

          Default configuration applied to all tools in this set. Defaults: `enabled` true, `permission_policy` `always_allow`.

    - `version: optional number or null`

      The specific `agent` version to use. Omit, or send null, to use the latest version.

      format: int32

- `environment_id: string`

  ARN of the sandbox where the session's built-in tools run. Up to 2048 printable ASCII characters, with no space and no `#`.

  maxLength: 2048, pattern: ^arn:[!-"$-~]*$

- `budget: optional BetaManagedAgentsBudgetLimit`

  Enforced spend ceiling for the session. Omit to create an uncapped session. Every model the session can run (the agent's model and the model of each agent in its `multiagent` roster) must have a list price, or the request fails with a 400 error. If the service does not support this field, the request fails with a 400 error that names `budget`, and the session is not created. A retry does not help. A session created without this field has no spend ceiling, so send the request again without it only if you accept that.

  - `type: "limit"`

  - `max_list_cost: BetaMonetaryAmount`

    Maximum list cost the session may accrue. List price is used regardless of any negotiated discount, so the cap fires at or before the actual charge.

    - `amount: string`

      Amount in minor units of the currency, as an integer decimal string with no leading zeros: "2500" is $25.00 and "50" is fifty cents. A string rather than a number so no float rounding is ever applied.

      maxLength: 19, pattern: ^(0|[1-9]\d*)$

    - `currency: BetaCurrency`

      Uppercase ISO-4217 currency code. `USD` is the only currency currently supported; the accepted set is closed and grows only when a new currency is priced.

- `execution_identity: optional BetaManagedAgentsBedrockExecutionIdentityParams`

  The IAM role that the session runs as, in your account, as an object: `{"type": "aws_role", "role_arn": "<role ARN>"}`. It is not the execution role of the sandbox that `environment_id` names. `role_arn` is the older name for this field. New code uses this field. A request with both fails with a 400 error. If the agent has a list of allowed roles, which no response shows, the role must be in that list, also when the session takes the agent's role, or the request fails with a 400 error. If that happens, use a new agent, which has no list.

  If you sign in as an IAM role, name the role here. If you leave out this field and `role_arn`, Amazon Bedrock can add a role, the session can take the agent's `execution_identity`, or the request can fail with a 400 error. To be sure of the role, name it.

  If you signed in through an identity provider (`person_actor`), you cannot name a role: a request that holds this field or `role_arn` fails. Amazon Bedrock can also refuse every agent operation, such as create agent and list agents. Leave out this field and `role_arn`, and send in `agent` only the ID of an agent that has an `execution_identity`. Only a caller that signs in as an IAM role can create that agent and give you its ID. The session runs as the agent's role. A create-session request on an agent with no role fails with a 400 error.

  - `BetaManagedAgentsAWSRoleExecutionIdentityParams object`

    An AWS IAM role principal.

    - `type: "aws_role"`

    - `role_arn: string`

      The IAM role's ARN, e.g. "arn:aws:iam::123456789012:role/my-agent-runner". Maximum 2048 characters.

      maxLength: 2048, pattern: ^arn:aws(-[a-z]+)*:iam::[0-9]{12}:role/[\w+=,.@/-]+$

- `initial_events: optional array of BetaManagedAgentsBedrockSessionInitialEventParams or null`

  Initial events to send to the `session` at creation, processed in order. Supports only `user.message` events. Maximum 50 events. Null is treated as absent.

  - `BetaManagedAgentsBedrockUserMessageEventParams object`

    Parameters for sending a user message to the session.

    - `type: "user.message"`

    - `content: array of BetaManagedAgentsBedrockUserContentBlock`

      Array of content blocks for the user message.

      - `BetaManagedAgentsTextBlock object`

        Regular text content.

        - `type: "text"`

        - `text: string`

          The text content.

          minLength: 1

      - `BetaManagedAgentsBedrockImageBlock object`

        Image content, specified directly as base64 data. Amazon Bedrock does not take an image by URL or by file ID.

        - `type: "image"`

        - `source: BetaManagedAgentsBedrockImageSource`

          The source of the image data.

          - `BetaManagedAgentsBase64ImageSource object`

            Base64-encoded image data.

            - `type: "base64"`

            - `data: string`

              Base64-encoded image data.

              minLength: 1

            - `media_type: string`

              MIME type of the image (e.g., "image/png", "image/jpeg", "image/gif", "image/webp").

              minLength: 1

      - `BetaManagedAgentsBedrockDocumentBlock object`

        Document content, specified directly as base64 data or as text. Amazon Bedrock does not take a document by URL or by file ID. A base64 document must be a PDF, with `media_type` set to `application/pdf`.

        - `type: "document"`

        - `source: BetaManagedAgentsBedrockDocumentSource`

          The source of the document data.

          - `BetaManagedAgentsBase64DocumentSource object`

            Base64-encoded document data.

            - `type: "base64"`

            - `data: string`

              Base64-encoded document data.

              minLength: 1

            - `media_type: string`

              MIME type of the document (e.g., "application/pdf").

              minLength: 1

          - `BetaManagedAgentsPlainTextDocumentSource object`

            Plain text document content.

            - `type: "text"`

            - `data: string`

              The plain text content.

              minLength: 1

            - `media_type: "text/plain"`

              MIME type of the text content. Must be "text/plain".

        - `context: optional string or null`

          Additional context about the document for the model.

        - `title: optional string or null`

          The title of the document.

- `metadata: optional map[string]`

  Arbitrary key-value metadata attached to the session. Maximum 16 pairs, keys up to 64 chars, values up to 512 chars.

- `resources: optional array of BetaManagedAgentsBedrockSessionResourceParams or null`

  Resources for the session's sandbox. Maximum 8 `memory_store` entries, and 20 of the other types together. Null is treated as absent.

  - `BetaManagedAgentsMemoryStoreResourceParam object`

    Parameters for attaching a memory store to an agent session.

    - `type: "memory_store"`

    - `memory_store_id: string`

      The memory store ID (memstore_...). Must belong to the caller's organization and workspace.

      pattern: ^memstore_[a-zA-Z0-9_]+$

    - `access: optional "read_write" or "read_only" or null`

      Access mode for the mounted store. Defaults to read_write. read_only mounts the store as a read-only filesystem.

      - `"read_write"`

      - `"read_only"`

    - `instructions: optional string or null`

      Per-attachment guidance for the agent on how to use this store. Rendered into the memory section of the system prompt. Max 4096 chars.

      maxLength: 4096

  - `BetaManagedAgentsS3MountResourceParams object`

    An S3 folder to mount into the session's sandbox. It is mounted each time the sandbox starts. If S3 folders and files are not turned on for your account, the create-session request fails with a 400 error: ask your AWS contact. The session's `environment_id` must name an AgentCore Runtime on platform version V2, or an endpoint of one, and that runtime's image must be able to mount S3 folders (the Claude Managed Agents for Amazon Bedrock guide shows how to build one). Otherwise the create-session request fails with a 400 error, or every start of the sandbox fails with `s3_mount_error`. The session's agent must have the `read` tool enabled.

    - `type: "s3_mount"`

    - `mount_as: "read_write" or "read_only"`

      The mode the folder is mounted in each time the sandbox starts. Required, so no folder starts writable unless you ask for it. In a `read_write` folder a tool can create, replace and delete files, but cannot append to or rename them. A save that appends, renames or changes a file in place fails and can leave the file empty, so a tool should build the file elsewhere and copy it in.

      This is only the starting mode. Code in the sandbox may be able to mount the folder again in the other mode, and can call S3 directly as the execution role of the sandbox that `environment_id` names. That role is not the one in `execution_identity`. To keep a folder read-only, give the sandbox's execution role no write access to it.

      In either mode, the sandbox's execution role must be able to list and read the folder. A folder that it can write but not read can mount while it is empty, and then fail at every start with `s3_access_denied_error` once it holds a file.

      - `"read_write"`

      - `"read_only"`

    - `mount_path: string`

      Where the folder is mounted in the sandbox: a path under `/mnt/` of letters, digits, `.`, `_`, `-` and `/`, with no empty, "." or ".." segment and no trailing `/`. Up to 1024 characters, and up to 255 characters in each segment. A segment is the text between two `/`, or the text after the last `/`. Not `/mnt/workspace` or anything under it.

      maxLength: 1024, pattern: ^/mnt(/[A-Za-z0-9._-]+)+$

    - `region: string`

      AWS Region of the bucket, such as `us-east-1`.

      minLength: 1, maxLength: 32, pattern: ^[a-z]{2}(-[a-z]+)+-[0-9]+$

    - `s3_uri: string`

      The S3 folder, as `s3://bucket/folder/` with one or more folder names. Up to 1024 characters, with any `{session_id}` filled in. The bucket must be a general purpose bucket. Use the bucket's name, not an access point alias. A folder name can be the template variable `{session_id}`. Send those characters as written: the service replaces them with the session's ID when the session is created.

      maxLength: 1024, pattern: ^s3://[a-z0-9][a-z0-9.-]{1,61}[a-z0-9](/(\{session_id\}|[A-Za-z0-9][A-Za-z0-9._-]{0,254}))+/?$

    - `description: optional string or null`

      What the folder holds. Given to the model as context. Up to 1024 characters.

      maxLength: 1024

    - `instructions: optional string or null`

      How the agent should use the folder. Given to the model as context. Up to 4096 characters.

      maxLength: 4096

    - `is_output: optional boolean or null`

      Whether the agent writes finished work here. If true, the model is told to put finished work there. Defaults to false, which null also selects. Needs `mount_as` to be `read_write`.

  - `BetaManagedAgentsS3ObjectResourceParams object`

    One S3 object to copy into the session's sandbox. It is copied when the sandbox first starts, and again at a later start only if the copy is gone. To keep a changed file, have the agent save it in an `s3_mount` folder mounted `read_write`. An object can be up to 100 MB, and the objects of one session up to 250 MB in all, where 1 MB is 1,000,000 bytes. If S3 folders and files are not turned on for your account, the create-session request fails with a 400 error: ask your AWS contact. The session's `environment_id` must name an AgentCore Runtime on platform version V2, or an endpoint of one, and that runtime's image must support S3 folders and files (the Claude Managed Agents for Amazon Bedrock guide shows how to build one). Otherwise the create-session request fails with a 400 error, or every start of the sandbox fails with `s3_copy_error`. The session's agent must have the `read` tool enabled. The sandbox's execution role must be able to read the object. That role is not the one in `execution_identity`.

    - `type: "s3_object"`

    - `mount_path: string`

      Full path of the copied file, its name included: a path under `/mnt/` of letters, digits, `.`, `_`, `-` and `/`, with no empty, "." or ".." segment and no trailing `/`. Up to 1024 characters, and up to 255 characters in each segment. A segment is the text between two `/`, or the text after the last `/`. Not `/mnt/workspace` itself; a path under it is accepted. The copy fails with `s3_copy_error` if the session's tools cannot write there, so use a path they can write to, such as one under `/mnt/workspace`. It fails with `mount_path_conflict_error` if the path is on storage shared between sessions.

      maxLength: 1024, pattern: ^/mnt(/[A-Za-z0-9._-]+)+$

    - `region: string`

      AWS Region of the bucket, such as `us-east-1`.

      minLength: 1, maxLength: 32, pattern: ^[a-z]{2}(-[a-z]+)+-[0-9]+$

    - `s3_uri: string`

      The S3 object, as `s3://bucket/name` or `s3://bucket/folder/name`, with no trailing `/`. Up to 1024 bytes in total, with any `{session_id}` filled in, and up to 255 bytes in each name after the bucket. The bucket must be a general purpose bucket. Use the bucket's name, not an access point alias.

      Each folder name must begin with an ASCII letter or digit and hold only ASCII letters, digits, `.`, `_` and `-`.

      The object's own name is accepted if it follows the same rule. Other names can fail with a 400 error, as `Q3 report.xlsx` does, and a retry does not help. Copy the object to a name that follows the rule, and send that name. For more on object names, see the Claude Managed Agents for Amazon Bedrock guide.

      Any name after the bucket can instead be exactly the template variable `{session_id}`, with no other text in that name. Send those characters as written: the service replaces them with the session's ID when the session is created.

      maxLength: 1024, pattern: ^s3://[a-z0-9][a-z0-9.-]{1,61}[a-z0-9]/((\{session_id\}|[A-Za-z0-9][A-Za-z0-9._-]{0,254})/)*(\{session_id\}|[^\x00-\x20\x22-\x25\x2A\x2D\x2F\x3C\x3E\x3F\x5B-\x5E\x60\x7B-\x9F][^\x00-\x1F\x22-\x25\x2A\x2F\x3C\x3E\x3F\x5B-\x5E\x60\x7B-\x9F]{0,254})$

    - `description: optional string or null`

      What the file holds. Given to the model as context. Up to 1024 characters.

      maxLength: 1024

    - `instructions: optional string or null`

      How the agent should use the file. Given to the model as context. Up to 4096 characters.

      maxLength: 4096

  - `BetaManagedAgentsSandboxPathResourceParams object`

    A folder or file that the session's sandbox already holds. Nothing is mounted, and the path is not checked to exist. The session's agent must have the `read` tool enabled.

    - `type: "sandbox_path"`

    - `path: string`

      Absolute path of the folder or file. Up to 1024 printable ASCII characters, with no ".." segment and no template variable.

      minLength: 1, maxLength: 1024, pattern: ^/[\x20-\x7E]*$

    - `description: optional string or null`

      What the path holds. Given to the model as context. Up to 1024 characters.

      maxLength: 1024

    - `instructions: optional string or null`

      How the agent should use the path. Given to the model as context. Up to 4096 characters.

      maxLength: 4096

    - `is_output: optional boolean or null`

      Whether the agent writes finished work here. If true, the model is told to put finished work there. Defaults to false, which null also selects.

- `role_arn: optional string`

  IAM role the session runs as, in your account. Up to 2048 characters. This is the older name for `execution_identity`, and every rule in that field's text applies to it. A request with both fields fails with a 400 error. An empty string does not leave this field out: the request fails with a 400 error.

  maxLength: 2048, pattern: ^arn:[!-9;-~]+:iam::[!-9;-~]+:role/[!-~]+$

- `title: optional string or null`

  Human-readable session title.

  maxLength: 500

- `working_directory: optional string or null`

  Absolute path in the sandbox where the session's built-in tools start. Up to 1024 printable ASCII characters, with no ".." segment. Defaults to `/mnt/workspace`, which null and an empty string also select.

  maxLength: 1024, pattern: ^(/[ -~]*)?$

#### Returns

- `BetaManagedAgentsBedrockSession object`

  A Managed Agents `session` on Amazon Bedrock.

  - `type: "session"`

  - `id: string`

    Unique identifier of the session.

    maxLength: 64, pattern: ^sesn_(local_)?01[1-9A-HJ-NP-Za-km-z]{22,}$

  - `agent: BetaManagedAgentsBedrockSessionAgent`

    The session's copy of its agent.

    - `type: "agent"`

    - `id: string`

      Unique identifier of the agent.

    - `description: string or null`

      Description of what the agent does. Null if unset.

    - `mcp_servers: array of BetaManagedAgentsGatewayMCPServer`

      MCP servers the agent connects to.

      - `BetaManagedAgentsAWSAgentCoreGatewayMCPServer object`

        MCP server connection through an Amazon Bedrock AgentCore gateway as returned in API responses.

        - `type: "aws_agentcore_gateway"`

        - `gateway_arn: string`

          ARN of the gateway.

        - `name: string`

          Unique name of this server, referenced by mcp_toolset configurations.

    - `model: BetaManagedAgentsModelConfig`

      Model the agent uses.

      - `id: BetaManagedAgentsModel`

        The model that will power your agent.

        See [models](https://docs.anthropic.com/en/docs/models-overview) for additional details and options.

        - `"claude-opus-5-6"`

          Powerful intelligence for coding, knowledge work, and long-running agents

        - `"claude-sonnet-5-6"`

          Efficient model for coding and agents

        - `"claude-fable-5-2"`

          Built for the most ambitious work in coding, enterprise workflows, and the sciences

        - `"claude-haiku-5-5"`

          Fastest model for high-volume, real-time tasks

        - `"claude-sonnet-5-5"`

          Efficient model for coding and agents

        - `"claude-opus-5-5"`

          Powerful intelligence for coding, knowledge work, and long-running agents

        - `"claude-fable-5-1"`

          Frontier intelligence for ambitious tasks across coding, scientific discovery, and enterprise workflows

        - `"claude-sonnet-5"`

          Efficient model for coding and agents

        - `"claude-fable-5"`

          Next generation of intelligence for the hardest knowledge work and coding problems

        - `"claude-opus-5"`

          Powerful intelligence for long-running agents and coding

        - `"claude-opus-4-8"`

          Powerful intelligence for long-running agents and coding

        - `"claude-opus-4-7"`

          Powerful intelligence for long-running agents and coding

        - `"claude-opus-4-6"`

          Powerful intelligence for long-running agents and coding

        - `"claude-sonnet-4-6"`

          Best combination of speed and intelligence

        - `"claude-haiku-4-5"`

        - `"claude-haiku-4-5-20251001"`

        - `"claude-opus-4-5"`

          **Deprecated**: Will reach end-of-life on January 22, 2027. Please migrate to claude-opus-5-5. Visit https://docs.anthropic.com/en/docs/resources/model-deprecations for more information.

          Powerful intelligence for long-running agents and coding

        - `"claude-opus-4-5-20251101"`

          **Deprecated**: Will reach end-of-life on January 22, 2027. Please migrate to claude-opus-5-5. Visit https://docs.anthropic.com/en/docs/resources/model-deprecations for more information.

          Powerful intelligence for long-running agents and coding

        - `string`

      - `effort: optional BetaManagedAgentsEffortLow or BetaManagedAgentsEffortMedium or BetaManagedAgentsEffortHigh or 2 more`

        How hard Claude works on each inference call. One of `low`, `medium`, `high`, `xhigh`, `max`. Always present; resolved to the per-model default at save time when not supplied.

        - `BetaManagedAgentsEffortLow object`

          Low effort. Favors latency over reasoning depth.

          - `type: "low"`

        - `BetaManagedAgentsEffortMedium object`

          Medium effort. Balances latency and reasoning depth.

          - `type: "medium"`

        - `BetaManagedAgentsEffortHigh object`

          High effort. Favors reasoning depth.

          - `type: "high"`

        - `BetaManagedAgentsEffortXHigh object`

          Extra-high effort. Not all models accept this level.

          - `type: "xhigh"`

        - `BetaManagedAgentsEffortMax object`

          Maximum effort. Favors reasoning depth over latency.

          - `type: "max"`

      - `inference_geo: optional string`

        Geographic region for model inference. When unset, requests fall through to the workspace's default_inference_geo.

      - `speed: optional "standard" or "fast"`

        Inference speed mode. `fast` provides significantly faster output token generation at premium pricing. Defaults to `standard`. Not all models support `fast`; invalid combinations are rejected at create time.

        - `"standard"`

        - `"fast"`

    - `multiagent: BetaManagedAgentsBedrockSessionMultiagent or null`

      Resolved multiagent orchestration configuration. Null when the agent is single-threaded.

      - `BetaManagedAgentsBedrockSessionMultiagentCoordinator object`

        Resolved coordinator topology with full agent definitions for each roster member.

        - `type: "coordinator"`

        - `agents: array of BetaManagedAgentsBedrockSessionRosterEntry`

          Full `agent` definitions the coordinator may spawn as session threads.

          - `BetaManagedAgentsBedrockSessionThreadAgent object`

            Resolved `agent` definition for a single `session_thread` on Amazon Bedrock. Snapshot of the agent at thread creation time. The multiagent roster is not repeated here; read it from the session's `agent`.

            - `type: "agent"`

            - `id: string`

              Unique identifier of the agent.

            - `description: string or null`

              Description of what the agent does. Null if unset.

            - `mcp_servers: array of BetaManagedAgentsGatewayMCPServer`

              MCP servers the agent connects to.

              - `BetaManagedAgentsAWSAgentCoreGatewayMCPServer object`

                MCP server connection through an Amazon Bedrock AgentCore gateway as returned in API responses.

            - `model: BetaManagedAgentsModelConfig`

              Model the agent uses.

            - `name: string`

              Human-readable name of the agent.

            - `skills: array of BetaManagedAgentsSandboxSkill`

              Folders of skills available to the agent, with `{session_id}` filled in.

              - `BetaManagedAgentsSandboxPathSkill object`

                A folder in the session's sandbox that contains skills, as returned in API responses.

                - `type: "sandbox_path"`

                - `path: string`

                  Absolute path of the folder.

              - `BetaManagedAgentsS3MountSkill object`

                An S3 folder that contains skills, as returned in API responses.

                - `type: "s3_mount"`

                - `mount_path: string`

                  Where the folder is mounted in the sandbox.

                - `region: string`

                  AWS Region of the bucket.

                - `s3_uri: string`

                  The S3 folder, with exactly one trailing `/`. `{session_id}` is returned as written.

            - `system: string or null`

              System prompt. Null if unset.

            - `tools: array of BetaManagedAgentsBedrockAgentTool`

              Tool configurations available to the agent.

              - `BetaManagedAgentsAgentToolset20260401 object`

                - `type: "agent_toolset_20260401"`

                - `configs: array of BetaManagedAgentsAgentToolConfig`

                  - `BetaManagedAgentsBashToolConfig object`

                    Configuration for the bash tool.

                    - `type: "bash"`

                    - `enabled: boolean`

                    - `name: "bash"`

                    - `permission_policy: BetaManagedAgentsAlwaysAllowPolicy or BetaManagedAgentsAlwaysAskPolicy or BetaManagedAgentsAutoPolicy`

                      Permission policy for tool execution.

                      - `BetaManagedAgentsAlwaysAllowPolicy object`

                        Tool calls are automatically approved without user confirmation.

                        - `type: "always_allow"`

                      - `BetaManagedAgentsAlwaysAskPolicy object`

                        Tool calls require user confirmation before execution.

                        - `type: "always_ask"`

                      - `BetaManagedAgentsAutoPolicy object`

                        The server decides each tool call individually: it judges, from the tool, its input, and the session content so far, whether the call is safe to execute or high-risk, and evaluates it to allow when judged safe and to deny when judged high-risk. A call the server cannot reach a judgement on evaluates to ask, or for some causes to deny, for example when the organization is out of credits or has reached a spend limit.

                        - `type: "auto"`

                  - `BetaManagedAgentsEditToolConfig object`

                    Configuration for the edit tool.

                    - `type: "edit"`

                    - `enabled: boolean`

                    - `name: "edit"`

                    - `permission_policy: BetaManagedAgentsAlwaysAllowPolicy or BetaManagedAgentsAlwaysAskPolicy or BetaManagedAgentsAutoPolicy`

                      Permission policy for tool execution.

                      - `BetaManagedAgentsAlwaysAllowPolicy object`

                        Tool calls are automatically approved without user confirmation.

                      - `BetaManagedAgentsAlwaysAskPolicy object`

                        Tool calls require user confirmation before execution.

                      - `BetaManagedAgentsAutoPolicy object`

                        The server decides each tool call individually: it judges, from the tool, its input, and the session content so far, whether the call is safe to execute or high-risk, and evaluates it to allow when judged safe and to deny when judged high-risk. A call the server cannot reach a judgement on evaluates to ask, or for some causes to deny, for example when the organization is out of credits or has reached a spend limit.

                  - `BetaManagedAgentsReadToolConfig object`

                    Configuration for the read tool.

                    - `type: "read"`

                    - `enabled: boolean`

                    - `name: "read"`

                    - `permission_policy: BetaManagedAgentsAlwaysAllowPolicy or BetaManagedAgentsAlwaysAskPolicy or BetaManagedAgentsAutoPolicy`

                      Permission policy for tool execution.

                      - `BetaManagedAgentsAlwaysAllowPolicy object`

                        Tool calls are automatically approved without user confirmation.

                      - `BetaManagedAgentsAlwaysAskPolicy object`

                        Tool calls require user confirmation before execution.

                      - `BetaManagedAgentsAutoPolicy object`

                        The server decides each tool call individually: it judges, from the tool, its input, and the session content so far, whether the call is safe to execute or high-risk, and evaluates it to allow when judged safe and to deny when judged high-risk. A call the server cannot reach a judgement on evaluates to ask, or for some causes to deny, for example when the organization is out of credits or has reached a spend limit.

                  - `BetaManagedAgentsWriteToolConfig object`

                    Configuration for the write tool.

                    - `type: "write"`

                    - `enabled: boolean`

                    - `name: "write"`

                    - `permission_policy: BetaManagedAgentsAlwaysAllowPolicy or BetaManagedAgentsAlwaysAskPolicy or BetaManagedAgentsAutoPolicy`

                      Permission policy for tool execution.

                      - `BetaManagedAgentsAlwaysAllowPolicy object`

                        Tool calls are automatically approved without user confirmation.

                      - `BetaManagedAgentsAlwaysAskPolicy object`

                        Tool calls require user confirmation before execution.

                      - `BetaManagedAgentsAutoPolicy object`

                        The server decides each tool call individually: it judges, from the tool, its input, and the session content so far, whether the call is safe to execute or high-risk, and evaluates it to allow when judged safe and to deny when judged high-risk. A call the server cannot reach a judgement on evaluates to ask, or for some causes to deny, for example when the organization is out of credits or has reached a spend limit.

                  - `BetaManagedAgentsGlobToolConfig object`

                    Configuration for the glob tool.

                    - `type: "glob"`

                    - `enabled: boolean`

                    - `name: "glob"`

                    - `permission_policy: BetaManagedAgentsAlwaysAllowPolicy or BetaManagedAgentsAlwaysAskPolicy or BetaManagedAgentsAutoPolicy`

                      Permission policy for tool execution.

                      - `BetaManagedAgentsAlwaysAllowPolicy object`

                        Tool calls are automatically approved without user confirmation.

                      - `BetaManagedAgentsAlwaysAskPolicy object`

                        Tool calls require user confirmation before execution.

                      - `BetaManagedAgentsAutoPolicy object`

                        The server decides each tool call individually: it judges, from the tool, its input, and the session content so far, whether the call is safe to execute or high-risk, and evaluates it to allow when judged safe and to deny when judged high-risk. A call the server cannot reach a judgement on evaluates to ask, or for some causes to deny, for example when the organization is out of credits or has reached a spend limit.

                  - `BetaManagedAgentsGrepToolConfig object`

                    Configuration for the grep tool.

                    - `type: "grep"`

                    - `enabled: boolean`

                    - `name: "grep"`

                    - `permission_policy: BetaManagedAgentsAlwaysAllowPolicy or BetaManagedAgentsAlwaysAskPolicy or BetaManagedAgentsAutoPolicy`

                      Permission policy for tool execution.

                      - `BetaManagedAgentsAlwaysAllowPolicy object`

                        Tool calls are automatically approved without user confirmation.

                      - `BetaManagedAgentsAlwaysAskPolicy object`

                        Tool calls require user confirmation before execution.

                      - `BetaManagedAgentsAutoPolicy object`

                        The server decides each tool call individually: it judges, from the tool, its input, and the session content so far, whether the call is safe to execute or high-risk, and evaluates it to allow when judged safe and to deny when judged high-risk. A call the server cannot reach a judgement on evaluates to ask, or for some causes to deny, for example when the organization is out of credits or has reached a spend limit.

                  - `BetaManagedAgentsWebFetchToolConfig object`

                    Configuration for the web_fetch tool.

                    - `type: "web_fetch"`

                    - `enabled: boolean`

                    - `name: "web_fetch"`

                    - `permission_policy: BetaManagedAgentsAlwaysAllowPolicy or BetaManagedAgentsAlwaysAskPolicy or BetaManagedAgentsAutoPolicy`

                      Permission policy for tool execution.

                      - `BetaManagedAgentsAlwaysAllowPolicy object`

                        Tool calls are automatically approved without user confirmation.

                      - `BetaManagedAgentsAlwaysAskPolicy object`

                        Tool calls require user confirmation before execution.

                      - `BetaManagedAgentsAutoPolicy object`

                        The server decides each tool call individually: it judges, from the tool, its input, and the session content so far, whether the call is safe to execute or high-risk, and evaluates it to allow when judged safe and to deny when judged high-risk. A call the server cannot reach a judgement on evaluates to ask, or for some causes to deny, for example when the organization is out of credits or has reached a spend limit.

                    - `url_sources: BetaManagedAgentsWebFetchURLSources or null`

                      Which sources contribute URLs the tool may fetch, always in the object form. Null when not set, which allows every source.

                      - `client_tool_results: BetaManagedAgentsWebFetchURLSourceToolFilter or null`

                        Which custom tools' results contribute URLs that may be fetched. Null when not set, which allows every custom tool's results.

                        - `BetaManagedAgentsWebFetchURLSourceAll object`

                          Every URL from this source may be fetched. This is the default.

                          - `type: "all"`

                        - `BetaManagedAgentsWebFetchURLSourceNone object`

                          This source contributes no URLs that may be fetched.

                          - `type: "none"`

                        - `BetaManagedAgentsWebFetchURLSourceOnly object`

                          Only the named tools' results contribute URLs that may be fetched.

                          - `type: "only"`

                          - `tools: array of BetaManagedAgentsWebFetchURLSourceToolReference`

                            The tools whose results contribute. Between 1 and 128 entries, each with a different name. An empty list is rejected; use "none" to allow no tool's results.

                            - `type: "tool_reference"`

                              Must be "tool_reference".

                            - `name: string`

                              Name of the tool. Compared exactly, so upper and lower case letters are different.

                              minLength: 1, maxLength: 128

                        - `BetaManagedAgentsWebFetchURLSourceExcept object`

                          Every tool's results contribute URLs that may be fetched, except the named tools' results.

                          - `type: "except"`

                          - `tools: array of BetaManagedAgentsWebFetchURLSourceToolReference`

                            The tools whose results do not contribute. Between 1 and 128 entries, each with a different name. An empty list is rejected; use "all" to leave out no tool's results.

                            - `type: "tool_reference"`

                              Must be "tool_reference".

                            - `name: string`

                              Name of the tool. Compared exactly, so upper and lower case letters are different.

                              minLength: 1, maxLength: 128

                      - `server_tool_results: BetaManagedAgentsWebFetchURLSourceToolFilter or null`

                        Which of the web_search and web_fetch tools' results contribute URLs that may be fetched. Null when not set, which allows both.

                      - `user_input: BetaManagedAgentsWebFetchURLSourceUserInput or null`

                        Whether URLs in the text of user messages may be fetched. Null when not set, which allows them.

                        - `BetaManagedAgentsWebFetchURLSourceAll object`

                          Every URL from this source may be fetched. This is the default.

                        - `BetaManagedAgentsWebFetchURLSourceNone object`

                          This source contributes no URLs that may be fetched.

                    - `allowed_domains: optional array of string`

                    - `blocked_domains: optional array of string`

                    - `max_content_tokens: optional number or null`

                      format: int32

                  - `BetaManagedAgentsWebSearchToolConfig object`

                    Configuration for the web_search tool.

                    - `type: "web_search"`

                    - `enabled: boolean`

                    - `name: "web_search"`

                    - `permission_policy: BetaManagedAgentsAlwaysAllowPolicy or BetaManagedAgentsAlwaysAskPolicy or BetaManagedAgentsAutoPolicy`

                      Permission policy for tool execution.

                      - `BetaManagedAgentsAlwaysAllowPolicy object`

                        Tool calls are automatically approved without user confirmation.

                      - `BetaManagedAgentsAlwaysAskPolicy object`

                        Tool calls require user confirmation before execution.

                      - `BetaManagedAgentsAutoPolicy object`

                        The server decides each tool call individually: it judges, from the tool, its input, and the session content so far, whether the call is safe to execute or high-risk, and evaluates it to allow when judged safe and to deny when judged high-risk. A call the server cannot reach a judgement on evaluates to ask, or for some causes to deny, for example when the organization is out of credits or has reached a spend limit.

                    - `allowed_domains: optional array of string`

                    - `blocked_domains: optional array of string`

                    - `user_location: optional BetaManagedAgentsUserLocation or null`

                      Approximate user location for search result localization.

                      - `type: "approximate"`

                        Location precision. Only "approximate" is supported.

                      - `city: optional string or null`

                        City name.

                        minLength: 1, maxLength: 255

                      - `country: optional string or null`

                        Two-letter ISO 3166-1 country code, uppercase.

                        pattern: ^[A-Z]{2}$

                      - `region: optional string or null`

                        Region or state name.

                        minLength: 1, maxLength: 255

                      - `timezone: optional string or null`

                        IANA timezone identifier, e.g. "America/Los_Angeles".

                        minLength: 1, maxLength: 255

                - `default_config: BetaManagedAgentsAgentToolsetDefaultConfig`

                  Resolved default configuration for agent tools.

                  - `enabled: boolean`

                  - `permission_policy: BetaManagedAgentsAlwaysAllowPolicy or BetaManagedAgentsAlwaysAskPolicy or BetaManagedAgentsAutoPolicy`

                    Permission policy for tool execution.

                    - `BetaManagedAgentsAlwaysAllowPolicy object`

                      Tool calls are automatically approved without user confirmation.

                    - `BetaManagedAgentsAlwaysAskPolicy object`

                      Tool calls require user confirmation before execution.

                    - `BetaManagedAgentsAutoPolicy object`

                      The server decides each tool call individually: it judges, from the tool, its input, and the session content so far, whether the call is safe to execute or high-risk, and evaluates it to allow when judged safe and to deny when judged high-risk. A call the server cannot reach a judgement on evaluates to ask, or for some causes to deny, for example when the organization is out of credits or has reached a spend limit.

              - `BetaManagedAgentsMCPToolset object`

                - `type: "mcp_toolset"`

                - `configs: array of BetaManagedAgentsMCPToolConfig`

                  - `enabled: boolean`

                  - `name: string`

                  - `permission_policy: BetaManagedAgentsAlwaysAllowPolicy or BetaManagedAgentsAlwaysAskPolicy or BetaManagedAgentsAutoPolicy`

                    Permission policy for tool execution.

                    - `BetaManagedAgentsAlwaysAllowPolicy object`

                      Tool calls are automatically approved without user confirmation.

                    - `BetaManagedAgentsAlwaysAskPolicy object`

                      Tool calls require user confirmation before execution.

                    - `BetaManagedAgentsAutoPolicy object`

                      The server decides each tool call individually: it judges, from the tool, its input, and the session content so far, whether the call is safe to execute or high-risk, and evaluates it to allow when judged safe and to deny when judged high-risk. A call the server cannot reach a judgement on evaluates to ask, or for some causes to deny, for example when the organization is out of credits or has reached a spend limit.

                - `default_config: BetaManagedAgentsMCPToolsetDefaultConfig`

                  Resolved default configuration for all tools from an MCP server.

                  - `enabled: boolean`

                  - `permission_policy: BetaManagedAgentsAlwaysAllowPolicy or BetaManagedAgentsAlwaysAskPolicy or BetaManagedAgentsAutoPolicy`

                    Permission policy for tool execution.

                    - `BetaManagedAgentsAlwaysAllowPolicy object`

                      Tool calls are automatically approved without user confirmation.

                    - `BetaManagedAgentsAlwaysAskPolicy object`

                      Tool calls require user confirmation before execution.

                    - `BetaManagedAgentsAutoPolicy object`

                      The server decides each tool call individually: it judges, from the tool, its input, and the session content so far, whether the call is safe to execute or high-risk, and evaluates it to allow when judged safe and to deny when judged high-risk. A call the server cannot reach a judgement on evaluates to ask, or for some causes to deny, for example when the organization is out of credits or has reached a spend limit.

                - `mcp_server_name: string`

              - `BetaManagedAgentsCustomTool object`

                A custom tool as returned in API responses.

                - `type: "custom"`

                - `description: string`

                - `input_schema: BetaManagedAgentsCustomToolInputSchema`

                  JSON Schema for custom tool input parameters.

                  - `type: "object"`

                  - `properties: optional map[unknown] or null`

                  - `required: optional array of string or null`

                - `name: string`

                - `permission_policy: optional BetaManagedAgentsAlwaysAllowPolicy or BetaManagedAgentsAlwaysAskPolicy or BetaManagedAgentsAutoPolicy`

                  Permission policy for this tool. Can be absent when none was set, which means always_allow.

                  - `BetaManagedAgentsAlwaysAllowPolicy object`

                    Tool calls are automatically approved without user confirmation.

                  - `BetaManagedAgentsAlwaysAskPolicy object`

                    Tool calls require user confirmation before execution.

                  - `BetaManagedAgentsAutoPolicy object`

                    The server decides each tool call individually: it judges, from the tool, its input, and the session content so far, whether the call is safe to execute or high-risk, and evaluates it to allow when judged safe and to deny when judged high-risk. A call the server cannot reach a judgement on evaluates to ask, or for some causes to deny, for example when the organization is out of credits or has reached a spend limit.

              - `BetaManagedAgentsMemoryToolset20261030 object`

                The memory toolset of an agent, with every default filled in.

                - `type: "memory_toolset_20261030"`

                - `configs: array of BetaManagedAgentsMemoryToolConfig`

                  The entries the request sent, in its order. Empty if it sent none.

                  - `type: BetaManagedAgentsMemoryToolName`

                    The same value as `name`.

                    - `"memory_list"`

                    - `"memory_read"`

                    - `"memory_search"`

                    - `"memory_write"`

                    - `"memory_str_replace"`

                    - `"memory_append"`

                    - `"memory_delete"`

                  - `enabled: boolean`

                  - `name: BetaManagedAgentsMemoryToolName`

                    Memory tool identifier. `memory_list`, `memory_read` and `memory_search` read. `memory_write`, `memory_str_replace`, `memory_append` and `memory_delete` write.

                  - `permission_policy: BetaManagedAgentsAlwaysAllowPolicy or BetaManagedAgentsAlwaysAskPolicy or BetaManagedAgentsAutoPolicy`

                    Permission policy for tool execution.

                    - `BetaManagedAgentsAlwaysAllowPolicy object`

                      Tool calls are automatically approved without user confirmation.

                    - `BetaManagedAgentsAlwaysAskPolicy object`

                      Tool calls require user confirmation before execution.

                    - `BetaManagedAgentsAutoPolicy object`

                      The server decides each tool call individually: it judges, from the tool, its input, and the session content so far, whether the call is safe to execute or high-risk, and evaluates it to allow when judged safe and to deny when judged high-risk. A call the server cannot reach a judgement on evaluates to ask, or for some causes to deny, for example when the organization is out of credits or has reached a spend limit.

                - `default_config: BetaManagedAgentsAgentToolsetDefaultConfig`

                  Resolved default configuration for agent tools.

            - `version: number`

              Version of the agent the snapshot was taken from.

              format: int32

    - `name: string`

      Human-readable name of the agent.

    - `skills: array of BetaManagedAgentsSandboxSkill`

      Folders of skills available to the agent, with `{session_id}` filled in.

      - `BetaManagedAgentsSandboxPathSkill object`

        A folder in the session's sandbox that contains skills, as returned in API responses.

      - `BetaManagedAgentsS3MountSkill object`

        An S3 folder that contains skills, as returned in API responses.

    - `system: string or null`

      System prompt. Null if unset.

    - `tools: array of BetaManagedAgentsBedrockAgentTool`

      Tool configurations available to the agent.

      - `BetaManagedAgentsAgentToolset20260401 object`

      - `BetaManagedAgentsMCPToolset object`

      - `BetaManagedAgentsCustomTool object`

        A custom tool as returned in API responses.

      - `BetaManagedAgentsMemoryToolset20261030 object`

        The memory toolset of an agent, with every default filled in.

    - `version: number`

      Version of the agent the session was created from.

      format: int32

  - `archived_at: string or null`

    When the session was archived. Null if not archived.

    format: date-time

  - `budget: BetaManagedAgentsBudgetLimit or null`

    The session's enforced spend ceiling, or null when no budget is set. The field can also be absent: read that as no budget.

    - `type: "limit"`

    - `max_list_cost: BetaMonetaryAmount`

      Maximum list cost the session may accrue. List price is used regardless of any negotiated discount, so the cap fires at or before the actual charge.

      - `amount: string`

        Amount in minor units of the currency, as an integer decimal string with no leading zeros: "2500" is $25.00 and "50" is fifty cents. A string rather than a number so no float rounding is ever applied.

        maxLength: 19, pattern: ^(0|[1-9]\d*)$

      - `currency: BetaCurrency`

        Uppercase ISO-4217 currency code. `USD` is the only currency currently supported; the accepted set is closed and grows only when a new currency is priced.

  - `created_at: string`

    When the session was created.

    format: date-time

  - `created_by: BetaManagedAgentsCallerIdentity or null`

    The caller that created the session. Null when no creator was recorded.

    - `BetaManagedAgentsPersonActor object`

      A person who signed in through an identity provider.

      - `type: "person_actor"`

      - `issuer: string`

        The person's identity provider.

        maxLength: 512

      - `subject: string`

        The person's subject at that identity provider.

        maxLength: 1024

    - `BetaManagedAgentsRoleActor object`

      An IAM role.

      - `type: "role_actor"`

      - `arn: string`

        The IAM role's ARN.

        maxLength: 768

      - `role_id: string`

        The IAM role's unique ID.

        maxLength: 128

    - `BetaManagedAgentsIAMUserActor object`

      An IAM user.

      - `type: "iam_user_actor"`

      - `arn: string`

        The IAM user's ARN at the time of the request. Renaming the user changes its ARN and not its ID.

        maxLength: 768

      - `iam_user_id: string`

        The IAM user's unique ID.

        maxLength: 128

    - `BetaManagedAgentsRootUserActor object`

      The root user of an AWS account.

      - `type: "root_user_actor"`

      - `arn: string`

        The root user's ARN.

        maxLength: 768

  - `environment_id: string`

    ARN of the sandbox where the session's built-in tools run.

  - `metadata: map[string]`

    Arbitrary key-value metadata.

  - `outcome_evaluations: array of BetaManagedAgentsOutcomeEvaluationResource`

    Per-outcome evaluation state. Amazon Bedrock does not support outcomes, so the list is empty unless the session already holds one.

    - `type: "outcome_evaluation"`

    - `completed_at: string or null`

      When the outcome reached a terminal result. Null while `pending`/`running`/`evaluating`.

      format: date-time

    - `description: string`

      What the agent should produce.

    - `explanation: string or null`

      Grader's verdict text from the most recent evaluation. For `satisfied`, explains why criteria are met; for `needs_revision` (intermediate), what's missing; for `failed`, why unrecoverable.

    - `iteration: number`

      0-indexed revision cycle the outcome is currently on.

      format: int32

    - `outcome_id: string`

      Server-generated outc_ ID for this outcome.

    - `result: string`

      Current evaluation state. `pending` before the agent begins work; `running` while producing or revising; `evaluating` while the grader scores; `satisfied`/`max_iterations_reached`/`failed`/`interrupted` are terminal.

  - `resource_arn: string or null`

    ARN of the session itself, not of an IAM role. It never changes. Null for a session that was created without one.

    maxLength: 512

  - `resources: array of BetaManagedAgentsBedrockSessionResource`

    Resources of the session's sandbox. They cannot be changed after the session is created.

    - `BetaManagedAgentsBedrockMemoryStoreResource object`

      A memory store attached to an agent session on Amazon Bedrock. `name` and `description` are copied from the memory store when the session is created.

      - `type: "memory_store"`

      - `id: string`

        Unique identifier of the resource.

        pattern: ^sesrsc_(local_)?01[1-9A-HJ-NP-Za-km-z]{22}$

      - `access: "read_write" or "read_only"`

        Access mode for the store. `read_write` if the request didn't set it.

        - `"read_write"`

        - `"read_only"`

      - `created_at: string`

        When the resource was created.

        format: date-time

      - `description: string`

        Description of the memory store when the session was created. Empty string when the store has none.

      - `instructions: string or null`

        Per-attachment guidance for the agent on how to use this store. Null if unset.

      - `memory_store_id: string`

        ID of the attached memory store (`memstore_...`).

      - `name: string`

        Display name of the memory store when the session was created.

      - `updated_at: string`

        When the resource was last updated.

        format: date-time

    - `BetaManagedAgentsS3MountResource object`

      An S3 folder mounted into the session's sandbox.

      - `type: "s3_mount"`

      - `id: string`

        Unique identifier of the resource.

        pattern: ^sesrsc_(local_)?01[1-9A-HJ-NP-Za-km-z]{22}$

      - `created_at: string`

        When the resource was created.

        format: date-time

      - `description: string or null`

        What the folder holds. Null if unset.

      - `instructions: string or null`

        How the agent should use the folder. Null if unset.

      - `is_output: boolean`

        Whether the agent writes finished work here.

      - `mount_as: "read_write" or "read_only"`

        The mode the folder is mounted in each time the sandbox starts, as set when the session was created. It does not report the folder's current mode.

        - `"read_write"`

        - `"read_only"`

      - `mount_path: string`

        Where the folder is mounted in the sandbox.

      - `region: string`

        AWS Region of the bucket.

      - `s3_uri: string`

        The S3 folder, with `{session_id}` filled in and exactly one trailing `/`.

      - `updated_at: string`

        When the resource was last updated.

        format: date-time

    - `BetaManagedAgentsS3ObjectResource object`

      One S3 object copied into the session's sandbox.

      - `type: "s3_object"`

      - `id: string`

        Unique identifier of the resource.

        pattern: ^sesrsc_(local_)?01[1-9A-HJ-NP-Za-km-z]{22}$

      - `created_at: string`

        When the resource was created.

        format: date-time

      - `description: string or null`

        What the file holds. Null if unset.

      - `instructions: string or null`

        How the agent should use the file. Null if unset.

      - `mount_path: string`

        Full path of the copied file in the sandbox.

      - `region: string`

        AWS Region of the bucket.

      - `s3_uri: string`

        The S3 object, with `{session_id}` filled in.

      - `updated_at: string`

        When the resource was last updated.

        format: date-time

    - `BetaManagedAgentsSandboxPathResource object`

      A folder or file that the session's sandbox already holds.

      - `type: "sandbox_path"`

      - `id: string`

        Unique identifier of the resource.

        pattern: ^sesrsc_(local_)?01[1-9A-HJ-NP-Za-km-z]{22}$

      - `created_at: string`

        When the resource was created.

        format: date-time

      - `description: string or null`

        What the path holds. Null if unset.

      - `instructions: string or null`

        How the agent should use the path. Null if unset.

      - `is_output: boolean`

        Whether the agent writes finished work here.

      - `path: string`

        Absolute path of the folder or file.

      - `updated_at: string`

        When the resource was last updated.

        format: date-time

  - `stats: BetaManagedAgentsSessionStats`

    Timing statistics for the session.

    - `active_seconds: optional number`

      Cumulative time in seconds the session spent in `running` status. Excludes idle time.

      format: double

    - `duration_seconds: optional number`

      Elapsed time since session creation in seconds. For terminated sessions, frozen at the final update.

      format: double

  - `status: "rescheduling" or "running" or "idle" or "terminated"`

    Current status of the session.

    - `"rescheduling"`

      Transient error occurred, retrying automatically.

    - `"running"`

      Agent is actively executing.

    - `"idle"`

      Agent is waiting for input, including user messages or tool confirmations. Sessions start in idle.

    - `"terminated"`

      Session has ended, either due to an error or completion.

  - `title: string or null`

    Human-readable session title. Null until set.

  - `updated_at: string`

    When the session was last updated.

    format: date-time

  - `usage: BetaManagedAgentsSessionUsage`

    Cumulative token usage for the session.

    - `active_seconds: optional number`

      Cumulative time in seconds during which the session had at least one thread in running status. Overlapping activity from concurrent threads is counted once, unlike `stats.active_seconds`, which sums each thread's own active time. This is the duration the session's runtime cost is priced on.

      format: double

    - `cache_creation: optional BetaManagedAgentsCacheCreationUsage`

      Tokens used to create prompt cache entries, broken down by cache TTL.

      - `ephemeral_1h_input_tokens: optional number`

        Tokens used to create 1-hour ephemeral cache entries.

        format: int64

      - `ephemeral_5m_input_tokens: optional number`

        Tokens used to create 5-minute ephemeral cache entries.

        format: int64

    - `cache_read_input_tokens: optional number`

      Total tokens read from prompt cache.

      format: int64

    - `input_tokens: optional number`

      Total input tokens consumed across all turns.

      format: int64

    - `list_cost: optional BetaMonetaryAmount or null`

      Cumulative list cost of the session across all turns, priced at public list rates. Absent until cost tracking is available for the session.

    - `output_tokens: optional number`

      Total output tokens generated across all turns.

      format: int64

    - `server_tool_use: optional BetaManagedAgentsServerToolUsage or null`

      Cumulative server-executed tool usage across all turns. Absent until server-tool tracking is available for the session.

      - `web_fetch_requests: optional number`

        Number of server-executed web fetch requests.

        format: int32

      - `web_search_requests: optional number`

        Number of server-executed web search requests.

        format: int32

  - `working_directory: string`

    Absolute path in the sandbox where the session's built-in tools start.

  - `execution_identity: optional BetaManagedAgentsBedrockExecutionIdentity or null`

    The IAM role that the session runs as, as an object: `{"type": "aws_role", "role_arn": "<role ARN>"}`. The role is set when the session is created and does not change. It is not the execution role of the sandbox that `environment_id` names. This field is null only for a session that was stored with no role, which no request can create.

    - `BetaManagedAgentsAWSRoleExecutionIdentity object`

      An AWS IAM role principal as returned in API responses.

      - `type: "aws_role"`

      - `role_arn: string`

        The IAM role's ARN.

#### Example

```bash
curl https://bedrock.$AWS_REGION.amazonaws.com/anthropic/v1/sessions \
    -H 'Content-Type: application/json' \
    -H 'anthropic-version: 2026-10-21' \
    -H 'anthropic-beta: managed-agents-2026-04-01' \
    --aws-sigv4 "aws:amz:$AWS_REGION:bedrock" \
    --user "$AWS_ACCESS_KEY_ID:$AWS_SECRET_ACCESS_KEY" \
    -H "x-amz-security-token: $AWS_SESSION_TOKEN" \
    -d '{
          "agent": "agent_011CZkYpogX7uDKUyvBTophP",
          "environment_id": "arn:aws:bedrock-agentcore:us-east-1:111122223333:runtime/example-sandbox-a1b2c3d4e5",
          "execution_identity": {
            "role_arn": "arn:aws:iam::111122223333:role/ExampleRole",
            "type": "aws_role"
          },
          "initial_events": [
            {
              "content": [
                {
                  "text": "Summarize claim 2291.",
                  "type": "text"
                }
              ],
              "type": "user.message"
            }
          ],
          "resources": [
            {
              "mount_as": "read_write",
              "mount_path": "/mnt/outputs",
              "region": "us-east-1",
              "s3_uri": "s3://acme-agents/outputs/{session_id}/",
              "type": "s3_mount",
              "description": "The finished claim report",
              "is_output": true
            }
          ],
          "title": "Claim 2291"
        }'
```

##### Response (200)

```json
{
  "id": "sesn_011CZkZAtmR3yMPDzynEDxu7",
  "agent": {
    "id": "agent_011CZkYpogX7uDKUyvBTophP",
    "description": "A general-purpose starter agent.",
    "mcp_servers": [],
    "model": {
      "id": "us.anthropic.claude-sonnet-5-5",
      "effort": {
        "type": "low"
      },
      "inference_geo": "inference_geo",
      "speed": "standard"
    },
    "multiagent": null,
    "name": "My First Agent",
    "skills": [
      {
        "path": "/opt/company-skills",
        "type": "sandbox_path"
      }
    ],
    "system": "You are a general-purpose agent that can research, write code, run commands, and use connected tools to complete the user's task end to end.",
    "tools": [
      {
        "configs": [],
        "default_config": {
          "enabled": true,
          "permission_policy": {
            "type": "always_ask"
          }
        },
        "type": "agent_toolset_20260401"
      }
    ],
    "type": "agent",
    "version": 1
  },
  "archived_at": null,
  "budget": null,
  "created_at": "2026-03-15T10:00:00Z",
  "created_by": {
    "arn": "arn:aws:iam::111122223333:role/ExampleRole",
    "role_id": "AROAEXAMPLEID",
    "type": "role_actor"
  },
  "environment_id": "arn:aws:bedrock-agentcore:us-east-1:111122223333:runtime/example-sandbox-a1b2c3d4e5",
  "metadata": {
    "foo": "bar"
  },
  "outcome_evaluations": [],
  "resource_arn": null,
  "resources": [
    {
      "id": "sesrsc_011CZkZB2nPq8yVxKdE4wQ1b",
      "created_at": "2026-03-15T10:00:00Z",
      "description": "The finished claim report",
      "instructions": null,
      "is_output": true,
      "mount_as": "read_write",
      "mount_path": "/mnt/outputs",
      "region": "us-east-1",
      "s3_uri": "s3://acme-agents/outputs/sesn_011CZkZAtmR3yMPDzynEDxu7/",
      "type": "s3_mount",
      "updated_at": "2026-03-15T10:00:00Z"
    }
  ],
  "stats": {
    "active_seconds": 0,
    "duration_seconds": 0
  },
  "status": "idle",
  "title": "Claim 2291",
  "type": "session",
  "updated_at": "2026-03-15T10:00:00Z",
  "usage": {
    "active_seconds": 0,
    "cache_creation": {
      "ephemeral_1h_input_tokens": 0,
      "ephemeral_5m_input_tokens": 0
    },
    "cache_read_input_tokens": 0,
    "input_tokens": 0,
    "list_cost": {
      "amount": "2500",
      "currency": "USD"
    },
    "output_tokens": 0,
    "server_tool_use": {
      "web_fetch_requests": 0,
      "web_search_requests": 3
    }
  },
  "working_directory": "/mnt/workspace",
  "execution_identity": {
    "role_arn": "arn:aws:iam::111122223333:role/ExampleRole",
    "type": "aws_role"
  }
}
```

### List Sessions

**GET** `/anthropic/v1/sessions`

List Sessions

#### Query parameters

- `agent_id: optional string`

  Filter sessions created with this agent ID.

- `agent_version: optional number`

  Filter by agent version. Only applies when `agent_id` is also set.

  format: int32

- `"created_at[gt]": optional string`

  Return sessions created after this time (exclusive).

  format: date-time

- `"created_at[gte]": optional string`

  Return sessions created at or after this time (inclusive).

  format: date-time

- `"created_at[lt]": optional string`

  Return sessions created before this time (exclusive).

  format: date-time

- `"created_at[lte]": optional string`

  Return sessions created at or before this time (inclusive).

  format: date-time

- `created_by_me: optional boolean`

  When true, returns only sessions that the caller created. Default: false.

- `include_archived: optional boolean`

  When true, includes archived sessions. Default: false (exclude archived).

- `limit: optional number`

  Maximum results per page. Default 100, maximum 100.

  format: int32, maximum: 100

- `memory_store_id: optional string`

  Filter sessions whose resources contain a `memory_store` with this memory store ID.

- `order: optional "asc" or "desc"`

  Sort direction for results, ordered by `created_at`. Defaults to `desc` (newest first).

  - `"asc"`

  - `"desc"`

- `page: optional string`

  Opaque pagination cursor from a previous response.

- `"statuses[]": optional array of "rescheduling" or "running" or "idle" or "terminated"`

  Filter by session status. Repeat the parameter to match any of multiple statuses.

  - `"rescheduling"`

    Transient error occurred, retrying automatically.

  - `"running"`

    Agent is actively executing.

  - `"idle"`

    Agent is waiting for input, including user messages or tool confirmations. Sessions start in idle.

  - `"terminated"`

    Session has ended, either due to an error or completion.

#### Headers

- `"anthropic-version": optional string`

  The version of the Claude API you want to use.

  Read more about versioning and our version history [here](https://platform.claude.com/docs/en/api/versioning?sdk=http).

- `"anthropic-beta": optional array of AnthropicBeta`

  This endpoint is in beta: requests must send `managed-agents-2026-04-01` in this header.

  - `string`

  - `"computer-use-2024-10-22"`

  - `"computer-use-2025-01-24"`

  - `"output-128k-2025-02-19"`

  - `"mcp-client-2025-04-04"`

  - `"mcp-client-2025-11-20"`

  - `"dev-full-thinking-2025-05-14"`

  - `"interleaved-thinking-2025-05-14"`

  - `"code-execution-2025-05-22"`

  - `"context-1m-2025-08-07"`

  - `"context-management-2025-06-27"`

  - `"model-context-window-exceeded-2025-08-26"`

  - `"fast-mode-2026-02-01"`

  - `"output-300k-2026-03-24"`

  - `"user-profiles-2026-03-24"`

  - `"user-profiles-2026-08-18"`

  - `"user-profiles-2026-09-04"`

  - `"advisor-tool-2026-03-01"`

  - `"managed-agents-2026-04-01"`

  - `"dreaming-2026-04-21"`

  - `"thinking-token-count-2026-05-13"`

  - `"server-side-fallback-2026-06-01"`

  - `"server-side-fallback-2026-07-01"`

  - `"fallback-credit-2026-06-01"`

  - `"fallback-credit-2026-07-01"`

  - `"agent-memory-2026-07-22"`

  - `"mid-conversation-tool-changes-2026-07-01"`

  - `"compact-2026-01-12"`

  - `"computer-use-2025-11-24"`

  - `"mcp-tunnels-2026-06-22"`

  - `"structured-outputs-2025-11-13"`

  - `"task-budgets-2026-03-13"`

  - `"thinking-display-updates-2026-08-18"`

  - `"mid-conversation-output-config-2026-07-01"`

  - `"thinking-binding-controls-2026-08-01"`

  - `"mid-conversation-system-clear-at-2026-08-21"`

  - `"compact-2026-09-04"`

  - `"inline-tools-2026-09-15"`

  - `"mcp-client-2026-09-15"`

  - `"ce-plugins-2026-09-01"`

  - `"spend-limit-reads-2026-09-26"`

  - `"telemetry-destinations-2026-08-11"`

  - `"webhooks-2026-10-07"`

  - `"admin-user-sign-out-2026-10-08"`

  - `"message-threads-2026-08-12"`

  - `"analytics-usage-cost-2026-08-24"`

  - `"experimental-claude-tag-2026-10-21"`

  - `"admin-ip-allowlist-2026-10-22"`

  - `"ce-claude-code-managed-settings-2026-10-06"`

  - `"ce-connectors-2026-09-16"`

  - `"ce-project-tags-2026-10-09"`

  - `"efs-2026-10-01"`

  - `"google-managed-data-controls-2026-09-01"`

  - `"mcp-client-2026-11-21"`

  - `"platform-efs-attestation-2026-11-05"`

  - `"resumption-2026-10-08"`

  - `"thinking-display-titles-2026-12-01"`

  - `"user-profiles-billing-2026-10-01"`

#### Returns

- `data: array of BetaManagedAgentsBedrockSessionListItem`

  List of sessions.

  - `type: "session"`

  - `id: string`

    Unique identifier of the session.

    maxLength: 64, pattern: ^sesn_(local_)?01[1-9A-HJ-NP-Za-km-z]{22,}$

  - `agent: BetaManagedAgentsBedrockSessionListItemAgent`

    The ID and the version of the agent that the session was created from. Retrieve the session to read its copy of the agent.

    - `id: string`

      Unique identifier of the agent.

    - `version: number`

      Version of the agent the session was created from.

      format: int32

  - `archived_at: string or null`

    When the session was archived. Null if not archived.

    format: date-time

  - `created_at: string`

    When the session was created.

    format: date-time

  - `created_by_me: boolean`

    True when the caller that made this list request created the session. Otherwise false.

  - `resource_arn: string or null`

    ARN of the session itself, not of an IAM role. It never changes. Null for a session that was created without one.

    maxLength: 512

  - `resources: array of BetaManagedAgentsBedrockSessionListItemResource`

    The session's memory store resources, each as its type tag and two IDs. A list shows no other kind of resource: a session whose resources are all of other kinds has an empty list here. Retrieve the session to read every resource in full.

    - `BetaManagedAgentsBedrockSessionListItemMemoryStoreResource object`

      A memory store attached to a `session`, as the list of sessions on Amazon Bedrock returns it: the type tag and the two IDs only. Retrieve the session to read the resource's other fields.

      - `type: "memory_store"`

      - `id: string`

        Unique identifier of the resource.

        pattern: ^sesrsc_(local_)?01[1-9A-HJ-NP-Za-km-z]{22}$

      - `memory_store_id: string`

        ID of the attached memory store (`memstore_...`).

  - `status: "rescheduling" or "running" or "idle" or "terminated"`

    Current status of the session.

    - `"rescheduling"`

      Transient error occurred, retrying automatically.

    - `"running"`

      Agent is actively executing.

    - `"idle"`

      Agent is waiting for input, including user messages or tool confirmations. Sessions start in idle.

    - `"terminated"`

      Session has ended, either due to an error or completion.

  - `title: string or null`

    Human-readable session title. Null until set.

  - `updated_at: string`

    When the session was last updated.

    format: date-time

  - `usage: BetaManagedAgentsBedrockSessionListItemUsage or null`

    Cumulative token usage for the session. A list returns only `input_tokens` and `output_tokens`.

    - `input_tokens: optional number`

      Total input tokens consumed across all turns.

      format: int64

    - `output_tokens: optional number`

      Total output tokens generated across all turns.

      format: int64

- `next_page: optional string or null`

  Opaque cursor for the next page. Null or omitted when there are no more results.

  pattern: ^page_[A-Za-z0-9_-]+$

- `prev_page: optional string or null`

  Opaque cursor for the previous page. Null or omitted on the first page. Pass as the `page` parameter to navigate backward.

  pattern: ^page_[A-Za-z0-9_-]+$

#### Example

```bash
curl https://bedrock.$AWS_REGION.amazonaws.com/anthropic/v1/sessions \
    -H 'anthropic-version: 2026-10-21' \
    -H 'anthropic-beta: managed-agents-2026-04-01' \
    --aws-sigv4 "aws:amz:$AWS_REGION:bedrock" \
    --user "$AWS_ACCESS_KEY_ID:$AWS_SECRET_ACCESS_KEY" \
    -H "x-amz-security-token: $AWS_SESSION_TOKEN"
```

##### Response (200)

```json
{
  "data": [
    {
      "id": "sesn_011CZkZAtmR3yMPDzynEDxu7",
      "agent": {
        "id": "agent_011CZkYpogX7uDKUyvBTophP",
        "version": 1
      },
      "archived_at": null,
      "created_at": "2026-03-15T10:00:00Z",
      "created_by_me": true,
      "resource_arn": null,
      "resources": [
        {
          "id": "sesrsc_011CZkZB2nPq8yVxKdE4wQ1a",
          "memory_store_id": "memstore_01Wf3kQ8tZxB2mVr7HcJ4aNd",
          "type": "memory_store"
        }
      ],
      "status": "idle",
      "title": "Claim 2291",
      "type": "session",
      "updated_at": "2026-03-15T10:00:00Z",
      "usage": {
        "input_tokens": 0,
        "output_tokens": 0
      }
    }
  ],
  "next_page": "page_N",
  "prev_page": "page_N"
}
```

### Get Session

**GET** `/anthropic/v1/sessions/{session_id}`

Get Session

#### Path parameters

- `session_id: string`

  Unique identifier of the session to retrieve.

#### Headers

- `"anthropic-version": optional string`

  The version of the Claude API you want to use.

  Read more about versioning and our version history [here](https://platform.claude.com/docs/en/api/versioning?sdk=http).

- `"anthropic-beta": optional array of AnthropicBeta`

  This endpoint is in beta: requests must send `managed-agents-2026-04-01` in this header.

  - `string`

  - `"computer-use-2024-10-22"`

  - `"computer-use-2025-01-24"`

  - `"output-128k-2025-02-19"`

  - `"mcp-client-2025-04-04"`

  - `"mcp-client-2025-11-20"`

  - `"dev-full-thinking-2025-05-14"`

  - `"interleaved-thinking-2025-05-14"`

  - `"code-execution-2025-05-22"`

  - `"context-1m-2025-08-07"`

  - `"context-management-2025-06-27"`

  - `"model-context-window-exceeded-2025-08-26"`

  - `"fast-mode-2026-02-01"`

  - `"output-300k-2026-03-24"`

  - `"user-profiles-2026-03-24"`

  - `"user-profiles-2026-08-18"`

  - `"user-profiles-2026-09-04"`

  - `"advisor-tool-2026-03-01"`

  - `"managed-agents-2026-04-01"`

  - `"dreaming-2026-04-21"`

  - `"thinking-token-count-2026-05-13"`

  - `"server-side-fallback-2026-06-01"`

  - `"server-side-fallback-2026-07-01"`

  - `"fallback-credit-2026-06-01"`

  - `"fallback-credit-2026-07-01"`

  - `"agent-memory-2026-07-22"`

  - `"mid-conversation-tool-changes-2026-07-01"`

  - `"compact-2026-01-12"`

  - `"computer-use-2025-11-24"`

  - `"mcp-tunnels-2026-06-22"`

  - `"structured-outputs-2025-11-13"`

  - `"task-budgets-2026-03-13"`

  - `"thinking-display-updates-2026-08-18"`

  - `"mid-conversation-output-config-2026-07-01"`

  - `"thinking-binding-controls-2026-08-01"`

  - `"mid-conversation-system-clear-at-2026-08-21"`

  - `"compact-2026-09-04"`

  - `"inline-tools-2026-09-15"`

  - `"mcp-client-2026-09-15"`

  - `"ce-plugins-2026-09-01"`

  - `"spend-limit-reads-2026-09-26"`

  - `"telemetry-destinations-2026-08-11"`

  - `"webhooks-2026-10-07"`

  - `"admin-user-sign-out-2026-10-08"`

  - `"message-threads-2026-08-12"`

  - `"analytics-usage-cost-2026-08-24"`

  - `"experimental-claude-tag-2026-10-21"`

  - `"admin-ip-allowlist-2026-10-22"`

  - `"ce-claude-code-managed-settings-2026-10-06"`

  - `"ce-connectors-2026-09-16"`

  - `"ce-project-tags-2026-10-09"`

  - `"efs-2026-10-01"`

  - `"google-managed-data-controls-2026-09-01"`

  - `"mcp-client-2026-11-21"`

  - `"platform-efs-attestation-2026-11-05"`

  - `"resumption-2026-10-08"`

  - `"thinking-display-titles-2026-12-01"`

  - `"user-profiles-billing-2026-10-01"`

#### Returns

- `BetaManagedAgentsBedrockSession object`

  A Managed Agents `session` on Amazon Bedrock.

  - `type: "session"`

  - `id: string`

    Unique identifier of the session.

    maxLength: 64, pattern: ^sesn_(local_)?01[1-9A-HJ-NP-Za-km-z]{22,}$

  - `agent: BetaManagedAgentsBedrockSessionAgent`

    The session's copy of its agent.

    - `type: "agent"`

    - `id: string`

      Unique identifier of the agent.

    - `description: string or null`

      Description of what the agent does. Null if unset.

    - `mcp_servers: array of BetaManagedAgentsGatewayMCPServer`

      MCP servers the agent connects to.

      - `BetaManagedAgentsAWSAgentCoreGatewayMCPServer object`

        MCP server connection through an Amazon Bedrock AgentCore gateway as returned in API responses.

        - `type: "aws_agentcore_gateway"`

        - `gateway_arn: string`

          ARN of the gateway.

        - `name: string`

          Unique name of this server, referenced by mcp_toolset configurations.

    - `model: BetaManagedAgentsModelConfig`

      Model the agent uses.

      - `id: BetaManagedAgentsModel`

        The model that will power your agent.

        See [models](https://docs.anthropic.com/en/docs/models-overview) for additional details and options.

        - `"claude-opus-5-6"`

          Powerful intelligence for coding, knowledge work, and long-running agents

        - `"claude-sonnet-5-6"`

          Efficient model for coding and agents

        - `"claude-fable-5-2"`

          Built for the most ambitious work in coding, enterprise workflows, and the sciences

        - `"claude-haiku-5-5"`

          Fastest model for high-volume, real-time tasks

        - `"claude-sonnet-5-5"`

          Efficient model for coding and agents

        - `"claude-opus-5-5"`

          Powerful intelligence for coding, knowledge work, and long-running agents

        - `"claude-fable-5-1"`

          Frontier intelligence for ambitious tasks across coding, scientific discovery, and enterprise workflows

        - `"claude-sonnet-5"`

          Efficient model for coding and agents

        - `"claude-fable-5"`

          Next generation of intelligence for the hardest knowledge work and coding problems

        - `"claude-opus-5"`

          Powerful intelligence for long-running agents and coding

        - `"claude-opus-4-8"`

          Powerful intelligence for long-running agents and coding

        - `"claude-opus-4-7"`

          Powerful intelligence for long-running agents and coding

        - `"claude-opus-4-6"`

          Powerful intelligence for long-running agents and coding

        - `"claude-sonnet-4-6"`

          Best combination of speed and intelligence

        - `"claude-haiku-4-5"`

        - `"claude-haiku-4-5-20251001"`

        - `"claude-opus-4-5"`

          **Deprecated**: Will reach end-of-life on January 22, 2027. Please migrate to claude-opus-5-5. Visit https://docs.anthropic.com/en/docs/resources/model-deprecations for more information.

          Powerful intelligence for long-running agents and coding

        - `"claude-opus-4-5-20251101"`

          **Deprecated**: Will reach end-of-life on January 22, 2027. Please migrate to claude-opus-5-5. Visit https://docs.anthropic.com/en/docs/resources/model-deprecations for more information.

          Powerful intelligence for long-running agents and coding

        - `string`

      - `effort: optional BetaManagedAgentsEffortLow or BetaManagedAgentsEffortMedium or BetaManagedAgentsEffortHigh or 2 more`

        How hard Claude works on each inference call. One of `low`, `medium`, `high`, `xhigh`, `max`. Always present; resolved to the per-model default at save time when not supplied.

        - `BetaManagedAgentsEffortLow object`

          Low effort. Favors latency over reasoning depth.

          - `type: "low"`

        - `BetaManagedAgentsEffortMedium object`

          Medium effort. Balances latency and reasoning depth.

          - `type: "medium"`

        - `BetaManagedAgentsEffortHigh object`

          High effort. Favors reasoning depth.

          - `type: "high"`

        - `BetaManagedAgentsEffortXHigh object`

          Extra-high effort. Not all models accept this level.

          - `type: "xhigh"`

        - `BetaManagedAgentsEffortMax object`

          Maximum effort. Favors reasoning depth over latency.

          - `type: "max"`

      - `inference_geo: optional string`

        Geographic region for model inference. When unset, requests fall through to the workspace's default_inference_geo.

      - `speed: optional "standard" or "fast"`

        Inference speed mode. `fast` provides significantly faster output token generation at premium pricing. Defaults to `standard`. Not all models support `fast`; invalid combinations are rejected at create time.

        - `"standard"`

        - `"fast"`

    - `multiagent: BetaManagedAgentsBedrockSessionMultiagent or null`

      Resolved multiagent orchestration configuration. Null when the agent is single-threaded.

      - `BetaManagedAgentsBedrockSessionMultiagentCoordinator object`

        Resolved coordinator topology with full agent definitions for each roster member.

        - `type: "coordinator"`

        - `agents: array of BetaManagedAgentsBedrockSessionRosterEntry`

          Full `agent` definitions the coordinator may spawn as session threads.

          - `BetaManagedAgentsBedrockSessionThreadAgent object`

            Resolved `agent` definition for a single `session_thread` on Amazon Bedrock. Snapshot of the agent at thread creation time. The multiagent roster is not repeated here; read it from the session's `agent`.

            - `type: "agent"`

            - `id: string`

              Unique identifier of the agent.

            - `description: string or null`

              Description of what the agent does. Null if unset.

            - `mcp_servers: array of BetaManagedAgentsGatewayMCPServer`

              MCP servers the agent connects to.

              - `BetaManagedAgentsAWSAgentCoreGatewayMCPServer object`

                MCP server connection through an Amazon Bedrock AgentCore gateway as returned in API responses.

            - `model: BetaManagedAgentsModelConfig`

              Model the agent uses.

            - `name: string`

              Human-readable name of the agent.

            - `skills: array of BetaManagedAgentsSandboxSkill`

              Folders of skills available to the agent, with `{session_id}` filled in.

              - `BetaManagedAgentsSandboxPathSkill object`

                A folder in the session's sandbox that contains skills, as returned in API responses.

                - `type: "sandbox_path"`

                - `path: string`

                  Absolute path of the folder.

              - `BetaManagedAgentsS3MountSkill object`

                An S3 folder that contains skills, as returned in API responses.

                - `type: "s3_mount"`

                - `mount_path: string`

                  Where the folder is mounted in the sandbox.

                - `region: string`

                  AWS Region of the bucket.

                - `s3_uri: string`

                  The S3 folder, with exactly one trailing `/`. `{session_id}` is returned as written.

            - `system: string or null`

              System prompt. Null if unset.

            - `tools: array of BetaManagedAgentsBedrockAgentTool`

              Tool configurations available to the agent.

              - `BetaManagedAgentsAgentToolset20260401 object`

                - `type: "agent_toolset_20260401"`

                - `configs: array of BetaManagedAgentsAgentToolConfig`

                  - `BetaManagedAgentsBashToolConfig object`

                    Configuration for the bash tool.

                    - `type: "bash"`

                    - `enabled: boolean`

                    - `name: "bash"`

                    - `permission_policy: BetaManagedAgentsAlwaysAllowPolicy or BetaManagedAgentsAlwaysAskPolicy or BetaManagedAgentsAutoPolicy`

                      Permission policy for tool execution.

                      - `BetaManagedAgentsAlwaysAllowPolicy object`

                        Tool calls are automatically approved without user confirmation.

                        - `type: "always_allow"`

                      - `BetaManagedAgentsAlwaysAskPolicy object`

                        Tool calls require user confirmation before execution.

                        - `type: "always_ask"`

                      - `BetaManagedAgentsAutoPolicy object`

                        The server decides each tool call individually: it judges, from the tool, its input, and the session content so far, whether the call is safe to execute or high-risk, and evaluates it to allow when judged safe and to deny when judged high-risk. A call the server cannot reach a judgement on evaluates to ask, or for some causes to deny, for example when the organization is out of credits or has reached a spend limit.

                        - `type: "auto"`

                  - `BetaManagedAgentsEditToolConfig object`

                    Configuration for the edit tool.

                    - `type: "edit"`

                    - `enabled: boolean`

                    - `name: "edit"`

                    - `permission_policy: BetaManagedAgentsAlwaysAllowPolicy or BetaManagedAgentsAlwaysAskPolicy or BetaManagedAgentsAutoPolicy`

                      Permission policy for tool execution.

                      - `BetaManagedAgentsAlwaysAllowPolicy object`

                        Tool calls are automatically approved without user confirmation.

                      - `BetaManagedAgentsAlwaysAskPolicy object`

                        Tool calls require user confirmation before execution.

                      - `BetaManagedAgentsAutoPolicy object`

                        The server decides each tool call individually: it judges, from the tool, its input, and the session content so far, whether the call is safe to execute or high-risk, and evaluates it to allow when judged safe and to deny when judged high-risk. A call the server cannot reach a judgement on evaluates to ask, or for some causes to deny, for example when the organization is out of credits or has reached a spend limit.

                  - `BetaManagedAgentsReadToolConfig object`

                    Configuration for the read tool.

                    - `type: "read"`

                    - `enabled: boolean`

                    - `name: "read"`

                    - `permission_policy: BetaManagedAgentsAlwaysAllowPolicy or BetaManagedAgentsAlwaysAskPolicy or BetaManagedAgentsAutoPolicy`

                      Permission policy for tool execution.

                      - `BetaManagedAgentsAlwaysAllowPolicy object`

                        Tool calls are automatically approved without user confirmation.

                      - `BetaManagedAgentsAlwaysAskPolicy object`

                        Tool calls require user confirmation before execution.

                      - `BetaManagedAgentsAutoPolicy object`

                        The server decides each tool call individually: it judges, from the tool, its input, and the session content so far, whether the call is safe to execute or high-risk, and evaluates it to allow when judged safe and to deny when judged high-risk. A call the server cannot reach a judgement on evaluates to ask, or for some causes to deny, for example when the organization is out of credits or has reached a spend limit.

                  - `BetaManagedAgentsWriteToolConfig object`

                    Configuration for the write tool.

                    - `type: "write"`

                    - `enabled: boolean`

                    - `name: "write"`

                    - `permission_policy: BetaManagedAgentsAlwaysAllowPolicy or BetaManagedAgentsAlwaysAskPolicy or BetaManagedAgentsAutoPolicy`

                      Permission policy for tool execution.

                      - `BetaManagedAgentsAlwaysAllowPolicy object`

                        Tool calls are automatically approved without user confirmation.

                      - `BetaManagedAgentsAlwaysAskPolicy object`

                        Tool calls require user confirmation before execution.

                      - `BetaManagedAgentsAutoPolicy object`

                        The server decides each tool call individually: it judges, from the tool, its input, and the session content so far, whether the call is safe to execute or high-risk, and evaluates it to allow when judged safe and to deny when judged high-risk. A call the server cannot reach a judgement on evaluates to ask, or for some causes to deny, for example when the organization is out of credits or has reached a spend limit.

                  - `BetaManagedAgentsGlobToolConfig object`

                    Configuration for the glob tool.

                    - `type: "glob"`

                    - `enabled: boolean`

                    - `name: "glob"`

                    - `permission_policy: BetaManagedAgentsAlwaysAllowPolicy or BetaManagedAgentsAlwaysAskPolicy or BetaManagedAgentsAutoPolicy`

                      Permission policy for tool execution.

                      - `BetaManagedAgentsAlwaysAllowPolicy object`

                        Tool calls are automatically approved without user confirmation.

                      - `BetaManagedAgentsAlwaysAskPolicy object`

                        Tool calls require user confirmation before execution.

                      - `BetaManagedAgentsAutoPolicy object`

                        The server decides each tool call individually: it judges, from the tool, its input, and the session content so far, whether the call is safe to execute or high-risk, and evaluates it to allow when judged safe and to deny when judged high-risk. A call the server cannot reach a judgement on evaluates to ask, or for some causes to deny, for example when the organization is out of credits or has reached a spend limit.

                  - `BetaManagedAgentsGrepToolConfig object`

                    Configuration for the grep tool.

                    - `type: "grep"`

                    - `enabled: boolean`

                    - `name: "grep"`

                    - `permission_policy: BetaManagedAgentsAlwaysAllowPolicy or BetaManagedAgentsAlwaysAskPolicy or BetaManagedAgentsAutoPolicy`

                      Permission policy for tool execution.

                      - `BetaManagedAgentsAlwaysAllowPolicy object`

                        Tool calls are automatically approved without user confirmation.

                      - `BetaManagedAgentsAlwaysAskPolicy object`

                        Tool calls require user confirmation before execution.

                      - `BetaManagedAgentsAutoPolicy object`

                        The server decides each tool call individually: it judges, from the tool, its input, and the session content so far, whether the call is safe to execute or high-risk, and evaluates it to allow when judged safe and to deny when judged high-risk. A call the server cannot reach a judgement on evaluates to ask, or for some causes to deny, for example when the organization is out of credits or has reached a spend limit.

                  - `BetaManagedAgentsWebFetchToolConfig object`

                    Configuration for the web_fetch tool.

                    - `type: "web_fetch"`

                    - `enabled: boolean`

                    - `name: "web_fetch"`

                    - `permission_policy: BetaManagedAgentsAlwaysAllowPolicy or BetaManagedAgentsAlwaysAskPolicy or BetaManagedAgentsAutoPolicy`

                      Permission policy for tool execution.

                      - `BetaManagedAgentsAlwaysAllowPolicy object`

                        Tool calls are automatically approved without user confirmation.

                      - `BetaManagedAgentsAlwaysAskPolicy object`

                        Tool calls require user confirmation before execution.

                      - `BetaManagedAgentsAutoPolicy object`

                        The server decides each tool call individually: it judges, from the tool, its input, and the session content so far, whether the call is safe to execute or high-risk, and evaluates it to allow when judged safe and to deny when judged high-risk. A call the server cannot reach a judgement on evaluates to ask, or for some causes to deny, for example when the organization is out of credits or has reached a spend limit.

                    - `url_sources: BetaManagedAgentsWebFetchURLSources or null`

                      Which sources contribute URLs the tool may fetch, always in the object form. Null when not set, which allows every source.

                      - `client_tool_results: BetaManagedAgentsWebFetchURLSourceToolFilter or null`

                        Which custom tools' results contribute URLs that may be fetched. Null when not set, which allows every custom tool's results.

                        - `BetaManagedAgentsWebFetchURLSourceAll object`

                          Every URL from this source may be fetched. This is the default.

                          - `type: "all"`

                        - `BetaManagedAgentsWebFetchURLSourceNone object`

                          This source contributes no URLs that may be fetched.

                          - `type: "none"`

                        - `BetaManagedAgentsWebFetchURLSourceOnly object`

                          Only the named tools' results contribute URLs that may be fetched.

                          - `type: "only"`

                          - `tools: array of BetaManagedAgentsWebFetchURLSourceToolReference`

                            The tools whose results contribute. Between 1 and 128 entries, each with a different name. An empty list is rejected; use "none" to allow no tool's results.

                            - `type: "tool_reference"`

                              Must be "tool_reference".

                            - `name: string`

                              Name of the tool. Compared exactly, so upper and lower case letters are different.

                              minLength: 1, maxLength: 128

                        - `BetaManagedAgentsWebFetchURLSourceExcept object`

                          Every tool's results contribute URLs that may be fetched, except the named tools' results.

                          - `type: "except"`

                          - `tools: array of BetaManagedAgentsWebFetchURLSourceToolReference`

                            The tools whose results do not contribute. Between 1 and 128 entries, each with a different name. An empty list is rejected; use "all" to leave out no tool's results.

                            - `type: "tool_reference"`

                              Must be "tool_reference".

                            - `name: string`

                              Name of the tool. Compared exactly, so upper and lower case letters are different.

                              minLength: 1, maxLength: 128

                      - `server_tool_results: BetaManagedAgentsWebFetchURLSourceToolFilter or null`

                        Which of the web_search and web_fetch tools' results contribute URLs that may be fetched. Null when not set, which allows both.

                      - `user_input: BetaManagedAgentsWebFetchURLSourceUserInput or null`

                        Whether URLs in the text of user messages may be fetched. Null when not set, which allows them.

                        - `BetaManagedAgentsWebFetchURLSourceAll object`

                          Every URL from this source may be fetched. This is the default.

                        - `BetaManagedAgentsWebFetchURLSourceNone object`

                          This source contributes no URLs that may be fetched.

                    - `allowed_domains: optional array of string`

                    - `blocked_domains: optional array of string`

                    - `max_content_tokens: optional number or null`

                      format: int32

                  - `BetaManagedAgentsWebSearchToolConfig object`

                    Configuration for the web_search tool.

                    - `type: "web_search"`

                    - `enabled: boolean`

                    - `name: "web_search"`

                    - `permission_policy: BetaManagedAgentsAlwaysAllowPolicy or BetaManagedAgentsAlwaysAskPolicy or BetaManagedAgentsAutoPolicy`

                      Permission policy for tool execution.

                      - `BetaManagedAgentsAlwaysAllowPolicy object`

                        Tool calls are automatically approved without user confirmation.

                      - `BetaManagedAgentsAlwaysAskPolicy object`

                        Tool calls require user confirmation before execution.

                      - `BetaManagedAgentsAutoPolicy object`

                        The server decides each tool call individually: it judges, from the tool, its input, and the session content so far, whether the call is safe to execute or high-risk, and evaluates it to allow when judged safe and to deny when judged high-risk. A call the server cannot reach a judgement on evaluates to ask, or for some causes to deny, for example when the organization is out of credits or has reached a spend limit.

                    - `allowed_domains: optional array of string`

                    - `blocked_domains: optional array of string`

                    - `user_location: optional BetaManagedAgentsUserLocation or null`

                      Approximate user location for search result localization.

                      - `type: "approximate"`

                        Location precision. Only "approximate" is supported.

                      - `city: optional string or null`

                        City name.

                        minLength: 1, maxLength: 255

                      - `country: optional string or null`

                        Two-letter ISO 3166-1 country code, uppercase.

                        pattern: ^[A-Z]{2}$

                      - `region: optional string or null`

                        Region or state name.

                        minLength: 1, maxLength: 255

                      - `timezone: optional string or null`

                        IANA timezone identifier, e.g. "America/Los_Angeles".

                        minLength: 1, maxLength: 255

                - `default_config: BetaManagedAgentsAgentToolsetDefaultConfig`

                  Resolved default configuration for agent tools.

                  - `enabled: boolean`

                  - `permission_policy: BetaManagedAgentsAlwaysAllowPolicy or BetaManagedAgentsAlwaysAskPolicy or BetaManagedAgentsAutoPolicy`

                    Permission policy for tool execution.

                    - `BetaManagedAgentsAlwaysAllowPolicy object`

                      Tool calls are automatically approved without user confirmation.

                    - `BetaManagedAgentsAlwaysAskPolicy object`

                      Tool calls require user confirmation before execution.

                    - `BetaManagedAgentsAutoPolicy object`

                      The server decides each tool call individually: it judges, from the tool, its input, and the session content so far, whether the call is safe to execute or high-risk, and evaluates it to allow when judged safe and to deny when judged high-risk. A call the server cannot reach a judgement on evaluates to ask, or for some causes to deny, for example when the organization is out of credits or has reached a spend limit.

              - `BetaManagedAgentsMCPToolset object`

                - `type: "mcp_toolset"`

                - `configs: array of BetaManagedAgentsMCPToolConfig`

                  - `enabled: boolean`

                  - `name: string`

                  - `permission_policy: BetaManagedAgentsAlwaysAllowPolicy or BetaManagedAgentsAlwaysAskPolicy or BetaManagedAgentsAutoPolicy`

                    Permission policy for tool execution.

                    - `BetaManagedAgentsAlwaysAllowPolicy object`

                      Tool calls are automatically approved without user confirmation.

                    - `BetaManagedAgentsAlwaysAskPolicy object`

                      Tool calls require user confirmation before execution.

                    - `BetaManagedAgentsAutoPolicy object`

                      The server decides each tool call individually: it judges, from the tool, its input, and the session content so far, whether the call is safe to execute or high-risk, and evaluates it to allow when judged safe and to deny when judged high-risk. A call the server cannot reach a judgement on evaluates to ask, or for some causes to deny, for example when the organization is out of credits or has reached a spend limit.

                - `default_config: BetaManagedAgentsMCPToolsetDefaultConfig`

                  Resolved default configuration for all tools from an MCP server.

                  - `enabled: boolean`

                  - `permission_policy: BetaManagedAgentsAlwaysAllowPolicy or BetaManagedAgentsAlwaysAskPolicy or BetaManagedAgentsAutoPolicy`

                    Permission policy for tool execution.

                    - `BetaManagedAgentsAlwaysAllowPolicy object`

                      Tool calls are automatically approved without user confirmation.

                    - `BetaManagedAgentsAlwaysAskPolicy object`

                      Tool calls require user confirmation before execution.

                    - `BetaManagedAgentsAutoPolicy object`

                      The server decides each tool call individually: it judges, from the tool, its input, and the session content so far, whether the call is safe to execute or high-risk, and evaluates it to allow when judged safe and to deny when judged high-risk. A call the server cannot reach a judgement on evaluates to ask, or for some causes to deny, for example when the organization is out of credits or has reached a spend limit.

                - `mcp_server_name: string`

              - `BetaManagedAgentsCustomTool object`

                A custom tool as returned in API responses.

                - `type: "custom"`

                - `description: string`

                - `input_schema: BetaManagedAgentsCustomToolInputSchema`

                  JSON Schema for custom tool input parameters.

                  - `type: "object"`

                  - `properties: optional map[unknown] or null`

                  - `required: optional array of string or null`

                - `name: string`

                - `permission_policy: optional BetaManagedAgentsAlwaysAllowPolicy or BetaManagedAgentsAlwaysAskPolicy or BetaManagedAgentsAutoPolicy`

                  Permission policy for this tool. Can be absent when none was set, which means always_allow.

                  - `BetaManagedAgentsAlwaysAllowPolicy object`

                    Tool calls are automatically approved without user confirmation.

                  - `BetaManagedAgentsAlwaysAskPolicy object`

                    Tool calls require user confirmation before execution.

                  - `BetaManagedAgentsAutoPolicy object`

                    The server decides each tool call individually: it judges, from the tool, its input, and the session content so far, whether the call is safe to execute or high-risk, and evaluates it to allow when judged safe and to deny when judged high-risk. A call the server cannot reach a judgement on evaluates to ask, or for some causes to deny, for example when the organization is out of credits or has reached a spend limit.

              - `BetaManagedAgentsMemoryToolset20261030 object`

                The memory toolset of an agent, with every default filled in.

                - `type: "memory_toolset_20261030"`

                - `configs: array of BetaManagedAgentsMemoryToolConfig`

                  The entries the request sent, in its order. Empty if it sent none.

                  - `type: BetaManagedAgentsMemoryToolName`

                    The same value as `name`.

                    - `"memory_list"`

                    - `"memory_read"`

                    - `"memory_search"`

                    - `"memory_write"`

                    - `"memory_str_replace"`

                    - `"memory_append"`

                    - `"memory_delete"`

                  - `enabled: boolean`

                  - `name: BetaManagedAgentsMemoryToolName`

                    Memory tool identifier. `memory_list`, `memory_read` and `memory_search` read. `memory_write`, `memory_str_replace`, `memory_append` and `memory_delete` write.

                  - `permission_policy: BetaManagedAgentsAlwaysAllowPolicy or BetaManagedAgentsAlwaysAskPolicy or BetaManagedAgentsAutoPolicy`

                    Permission policy for tool execution.

                    - `BetaManagedAgentsAlwaysAllowPolicy object`

                      Tool calls are automatically approved without user confirmation.

                    - `BetaManagedAgentsAlwaysAskPolicy object`

                      Tool calls require user confirmation before execution.

                    - `BetaManagedAgentsAutoPolicy object`

                      The server decides each tool call individually: it judges, from the tool, its input, and the session content so far, whether the call is safe to execute or high-risk, and evaluates it to allow when judged safe and to deny when judged high-risk. A call the server cannot reach a judgement on evaluates to ask, or for some causes to deny, for example when the organization is out of credits or has reached a spend limit.

                - `default_config: BetaManagedAgentsAgentToolsetDefaultConfig`

                  Resolved default configuration for agent tools.

            - `version: number`

              Version of the agent the snapshot was taken from.

              format: int32

    - `name: string`

      Human-readable name of the agent.

    - `skills: array of BetaManagedAgentsSandboxSkill`

      Folders of skills available to the agent, with `{session_id}` filled in.

      - `BetaManagedAgentsSandboxPathSkill object`

        A folder in the session's sandbox that contains skills, as returned in API responses.

      - `BetaManagedAgentsS3MountSkill object`

        An S3 folder that contains skills, as returned in API responses.

    - `system: string or null`

      System prompt. Null if unset.

    - `tools: array of BetaManagedAgentsBedrockAgentTool`

      Tool configurations available to the agent.

      - `BetaManagedAgentsAgentToolset20260401 object`

      - `BetaManagedAgentsMCPToolset object`

      - `BetaManagedAgentsCustomTool object`

        A custom tool as returned in API responses.

      - `BetaManagedAgentsMemoryToolset20261030 object`

        The memory toolset of an agent, with every default filled in.

    - `version: number`

      Version of the agent the session was created from.

      format: int32

  - `archived_at: string or null`

    When the session was archived. Null if not archived.

    format: date-time

  - `budget: BetaManagedAgentsBudgetLimit or null`

    The session's enforced spend ceiling, or null when no budget is set. The field can also be absent: read that as no budget.

    - `type: "limit"`

    - `max_list_cost: BetaMonetaryAmount`

      Maximum list cost the session may accrue. List price is used regardless of any negotiated discount, so the cap fires at or before the actual charge.

      - `amount: string`

        Amount in minor units of the currency, as an integer decimal string with no leading zeros: "2500" is $25.00 and "50" is fifty cents. A string rather than a number so no float rounding is ever applied.

        maxLength: 19, pattern: ^(0|[1-9]\d*)$

      - `currency: BetaCurrency`

        Uppercase ISO-4217 currency code. `USD` is the only currency currently supported; the accepted set is closed and grows only when a new currency is priced.

  - `created_at: string`

    When the session was created.

    format: date-time

  - `created_by: BetaManagedAgentsCallerIdentity or null`

    The caller that created the session. Null when no creator was recorded.

    - `BetaManagedAgentsPersonActor object`

      A person who signed in through an identity provider.

      - `type: "person_actor"`

      - `issuer: string`

        The person's identity provider.

        maxLength: 512

      - `subject: string`

        The person's subject at that identity provider.

        maxLength: 1024

    - `BetaManagedAgentsRoleActor object`

      An IAM role.

      - `type: "role_actor"`

      - `arn: string`

        The IAM role's ARN.

        maxLength: 768

      - `role_id: string`

        The IAM role's unique ID.

        maxLength: 128

    - `BetaManagedAgentsIAMUserActor object`

      An IAM user.

      - `type: "iam_user_actor"`

      - `arn: string`

        The IAM user's ARN at the time of the request. Renaming the user changes its ARN and not its ID.

        maxLength: 768

      - `iam_user_id: string`

        The IAM user's unique ID.

        maxLength: 128

    - `BetaManagedAgentsRootUserActor object`

      The root user of an AWS account.

      - `type: "root_user_actor"`

      - `arn: string`

        The root user's ARN.

        maxLength: 768

  - `environment_id: string`

    ARN of the sandbox where the session's built-in tools run.

  - `metadata: map[string]`

    Arbitrary key-value metadata.

  - `outcome_evaluations: array of BetaManagedAgentsOutcomeEvaluationResource`

    Per-outcome evaluation state. Amazon Bedrock does not support outcomes, so the list is empty unless the session already holds one.

    - `type: "outcome_evaluation"`

    - `completed_at: string or null`

      When the outcome reached a terminal result. Null while `pending`/`running`/`evaluating`.

      format: date-time

    - `description: string`

      What the agent should produce.

    - `explanation: string or null`

      Grader's verdict text from the most recent evaluation. For `satisfied`, explains why criteria are met; for `needs_revision` (intermediate), what's missing; for `failed`, why unrecoverable.

    - `iteration: number`

      0-indexed revision cycle the outcome is currently on.

      format: int32

    - `outcome_id: string`

      Server-generated outc_ ID for this outcome.

    - `result: string`

      Current evaluation state. `pending` before the agent begins work; `running` while producing or revising; `evaluating` while the grader scores; `satisfied`/`max_iterations_reached`/`failed`/`interrupted` are terminal.

  - `resource_arn: string or null`

    ARN of the session itself, not of an IAM role. It never changes. Null for a session that was created without one.

    maxLength: 512

  - `resources: array of BetaManagedAgentsBedrockSessionResource`

    Resources of the session's sandbox. They cannot be changed after the session is created.

    - `BetaManagedAgentsBedrockMemoryStoreResource object`

      A memory store attached to an agent session on Amazon Bedrock. `name` and `description` are copied from the memory store when the session is created.

      - `type: "memory_store"`

      - `id: string`

        Unique identifier of the resource.

        pattern: ^sesrsc_(local_)?01[1-9A-HJ-NP-Za-km-z]{22}$

      - `access: "read_write" or "read_only"`

        Access mode for the store. `read_write` if the request didn't set it.

        - `"read_write"`

        - `"read_only"`

      - `created_at: string`

        When the resource was created.

        format: date-time

      - `description: string`

        Description of the memory store when the session was created. Empty string when the store has none.

      - `instructions: string or null`

        Per-attachment guidance for the agent on how to use this store. Null if unset.

      - `memory_store_id: string`

        ID of the attached memory store (`memstore_...`).

      - `name: string`

        Display name of the memory store when the session was created.

      - `updated_at: string`

        When the resource was last updated.

        format: date-time

    - `BetaManagedAgentsS3MountResource object`

      An S3 folder mounted into the session's sandbox.

      - `type: "s3_mount"`

      - `id: string`

        Unique identifier of the resource.

        pattern: ^sesrsc_(local_)?01[1-9A-HJ-NP-Za-km-z]{22}$

      - `created_at: string`

        When the resource was created.

        format: date-time

      - `description: string or null`

        What the folder holds. Null if unset.

      - `instructions: string or null`

        How the agent should use the folder. Null if unset.

      - `is_output: boolean`

        Whether the agent writes finished work here.

      - `mount_as: "read_write" or "read_only"`

        The mode the folder is mounted in each time the sandbox starts, as set when the session was created. It does not report the folder's current mode.

        - `"read_write"`

        - `"read_only"`

      - `mount_path: string`

        Where the folder is mounted in the sandbox.

      - `region: string`

        AWS Region of the bucket.

      - `s3_uri: string`

        The S3 folder, with `{session_id}` filled in and exactly one trailing `/`.

      - `updated_at: string`

        When the resource was last updated.

        format: date-time

    - `BetaManagedAgentsS3ObjectResource object`

      One S3 object copied into the session's sandbox.

      - `type: "s3_object"`

      - `id: string`

        Unique identifier of the resource.

        pattern: ^sesrsc_(local_)?01[1-9A-HJ-NP-Za-km-z]{22}$

      - `created_at: string`

        When the resource was created.

        format: date-time

      - `description: string or null`

        What the file holds. Null if unset.

      - `instructions: string or null`

        How the agent should use the file. Null if unset.

      - `mount_path: string`

        Full path of the copied file in the sandbox.

      - `region: string`

        AWS Region of the bucket.

      - `s3_uri: string`

        The S3 object, with `{session_id}` filled in.

      - `updated_at: string`

        When the resource was last updated.

        format: date-time

    - `BetaManagedAgentsSandboxPathResource object`

      A folder or file that the session's sandbox already holds.

      - `type: "sandbox_path"`

      - `id: string`

        Unique identifier of the resource.

        pattern: ^sesrsc_(local_)?01[1-9A-HJ-NP-Za-km-z]{22}$

      - `created_at: string`

        When the resource was created.

        format: date-time

      - `description: string or null`

        What the path holds. Null if unset.

      - `instructions: string or null`

        How the agent should use the path. Null if unset.

      - `is_output: boolean`

        Whether the agent writes finished work here.

      - `path: string`

        Absolute path of the folder or file.

      - `updated_at: string`

        When the resource was last updated.

        format: date-time

  - `stats: BetaManagedAgentsSessionStats`

    Timing statistics for the session.

    - `active_seconds: optional number`

      Cumulative time in seconds the session spent in `running` status. Excludes idle time.

      format: double

    - `duration_seconds: optional number`

      Elapsed time since session creation in seconds. For terminated sessions, frozen at the final update.

      format: double

  - `status: "rescheduling" or "running" or "idle" or "terminated"`

    Current status of the session.

    - `"rescheduling"`

      Transient error occurred, retrying automatically.

    - `"running"`

      Agent is actively executing.

    - `"idle"`

      Agent is waiting for input, including user messages or tool confirmations. Sessions start in idle.

    - `"terminated"`

      Session has ended, either due to an error or completion.

  - `title: string or null`

    Human-readable session title. Null until set.

  - `updated_at: string`

    When the session was last updated.

    format: date-time

  - `usage: BetaManagedAgentsSessionUsage`

    Cumulative token usage for the session.

    - `active_seconds: optional number`

      Cumulative time in seconds during which the session had at least one thread in running status. Overlapping activity from concurrent threads is counted once, unlike `stats.active_seconds`, which sums each thread's own active time. This is the duration the session's runtime cost is priced on.

      format: double

    - `cache_creation: optional BetaManagedAgentsCacheCreationUsage`

      Tokens used to create prompt cache entries, broken down by cache TTL.

      - `ephemeral_1h_input_tokens: optional number`

        Tokens used to create 1-hour ephemeral cache entries.

        format: int64

      - `ephemeral_5m_input_tokens: optional number`

        Tokens used to create 5-minute ephemeral cache entries.

        format: int64

    - `cache_read_input_tokens: optional number`

      Total tokens read from prompt cache.

      format: int64

    - `input_tokens: optional number`

      Total input tokens consumed across all turns.

      format: int64

    - `list_cost: optional BetaMonetaryAmount or null`

      Cumulative list cost of the session across all turns, priced at public list rates. Absent until cost tracking is available for the session.

    - `output_tokens: optional number`

      Total output tokens generated across all turns.

      format: int64

    - `server_tool_use: optional BetaManagedAgentsServerToolUsage or null`

      Cumulative server-executed tool usage across all turns. Absent until server-tool tracking is available for the session.

      - `web_fetch_requests: optional number`

        Number of server-executed web fetch requests.

        format: int32

      - `web_search_requests: optional number`

        Number of server-executed web search requests.

        format: int32

  - `working_directory: string`

    Absolute path in the sandbox where the session's built-in tools start.

  - `execution_identity: optional BetaManagedAgentsBedrockExecutionIdentity or null`

    The IAM role that the session runs as, as an object: `{"type": "aws_role", "role_arn": "<role ARN>"}`. The role is set when the session is created and does not change. It is not the execution role of the sandbox that `environment_id` names. This field is null only for a session that was stored with no role, which no request can create.

    - `BetaManagedAgentsAWSRoleExecutionIdentity object`

      An AWS IAM role principal as returned in API responses.

      - `type: "aws_role"`

      - `role_arn: string`

        The IAM role's ARN.

#### Example

```bash
curl https://bedrock.$AWS_REGION.amazonaws.com/anthropic/v1/sessions/$SESSION_ID \
    -H 'anthropic-version: 2026-10-21' \
    -H 'anthropic-beta: managed-agents-2026-04-01' \
    --aws-sigv4 "aws:amz:$AWS_REGION:bedrock" \
    --user "$AWS_ACCESS_KEY_ID:$AWS_SECRET_ACCESS_KEY" \
    -H "x-amz-security-token: $AWS_SESSION_TOKEN"
```

##### Response (200)

```json
{
  "id": "sesn_011CZkZAtmR3yMPDzynEDxu7",
  "agent": {
    "id": "agent_011CZkYpogX7uDKUyvBTophP",
    "description": "A general-purpose starter agent.",
    "mcp_servers": [],
    "model": {
      "id": "us.anthropic.claude-sonnet-5-5",
      "effort": {
        "type": "low"
      },
      "inference_geo": "inference_geo",
      "speed": "standard"
    },
    "multiagent": null,
    "name": "My First Agent",
    "skills": [
      {
        "path": "/opt/company-skills",
        "type": "sandbox_path"
      }
    ],
    "system": "You are a general-purpose agent that can research, write code, run commands, and use connected tools to complete the user's task end to end.",
    "tools": [
      {
        "configs": [],
        "default_config": {
          "enabled": true,
          "permission_policy": {
            "type": "always_ask"
          }
        },
        "type": "agent_toolset_20260401"
      }
    ],
    "type": "agent",
    "version": 1
  },
  "archived_at": null,
  "budget": null,
  "created_at": "2026-03-15T10:00:00Z",
  "created_by": {
    "arn": "arn:aws:iam::111122223333:role/ExampleRole",
    "role_id": "AROAEXAMPLEID",
    "type": "role_actor"
  },
  "environment_id": "arn:aws:bedrock-agentcore:us-east-1:111122223333:runtime/example-sandbox-a1b2c3d4e5",
  "metadata": {
    "foo": "bar"
  },
  "outcome_evaluations": [],
  "resource_arn": null,
  "resources": [
    {
      "id": "sesrsc_011CZkZB2nPq8yVxKdE4wQ1b",
      "created_at": "2026-03-15T10:00:00Z",
      "description": "The finished claim report",
      "instructions": null,
      "is_output": true,
      "mount_as": "read_write",
      "mount_path": "/mnt/outputs",
      "region": "us-east-1",
      "s3_uri": "s3://acme-agents/outputs/sesn_011CZkZAtmR3yMPDzynEDxu7/",
      "type": "s3_mount",
      "updated_at": "2026-03-15T10:00:00Z"
    }
  ],
  "stats": {
    "active_seconds": 0,
    "duration_seconds": 0
  },
  "status": "idle",
  "title": "Claim 2291",
  "type": "session",
  "updated_at": "2026-03-15T10:00:00Z",
  "usage": {
    "active_seconds": 0,
    "cache_creation": {
      "ephemeral_1h_input_tokens": 0,
      "ephemeral_5m_input_tokens": 0
    },
    "cache_read_input_tokens": 0,
    "input_tokens": 0,
    "list_cost": {
      "amount": "2500",
      "currency": "USD"
    },
    "output_tokens": 0,
    "server_tool_use": {
      "web_fetch_requests": 0,
      "web_search_requests": 3
    }
  },
  "working_directory": "/mnt/workspace",
  "execution_identity": {
    "role_arn": "arn:aws:iam::111122223333:role/ExampleRole",
    "type": "aws_role"
  }
}
```

### Update Session

**POST** `/anthropic/v1/sessions/{session_id}`

Update Session

#### Path parameters

- `session_id: string`

  Unique identifier of the session to update.

#### Headers

- `"anthropic-version": optional string`

  The version of the Claude API you want to use.

  Read more about versioning and our version history [here](https://platform.claude.com/docs/en/api/versioning?sdk=http).

- `"anthropic-beta": optional array of AnthropicBeta`

  This endpoint is in beta: requests must send `managed-agents-2026-04-01` in this header.

  - `string`

  - `"computer-use-2024-10-22"`

  - `"computer-use-2025-01-24"`

  - `"output-128k-2025-02-19"`

  - `"mcp-client-2025-04-04"`

  - `"mcp-client-2025-11-20"`

  - `"dev-full-thinking-2025-05-14"`

  - `"interleaved-thinking-2025-05-14"`

  - `"code-execution-2025-05-22"`

  - `"context-1m-2025-08-07"`

  - `"context-management-2025-06-27"`

  - `"model-context-window-exceeded-2025-08-26"`

  - `"fast-mode-2026-02-01"`

  - `"output-300k-2026-03-24"`

  - `"user-profiles-2026-03-24"`

  - `"user-profiles-2026-08-18"`

  - `"user-profiles-2026-09-04"`

  - `"advisor-tool-2026-03-01"`

  - `"managed-agents-2026-04-01"`

  - `"dreaming-2026-04-21"`

  - `"thinking-token-count-2026-05-13"`

  - `"server-side-fallback-2026-06-01"`

  - `"server-side-fallback-2026-07-01"`

  - `"fallback-credit-2026-06-01"`

  - `"fallback-credit-2026-07-01"`

  - `"agent-memory-2026-07-22"`

  - `"mid-conversation-tool-changes-2026-07-01"`

  - `"compact-2026-01-12"`

  - `"computer-use-2025-11-24"`

  - `"mcp-tunnels-2026-06-22"`

  - `"structured-outputs-2025-11-13"`

  - `"task-budgets-2026-03-13"`

  - `"thinking-display-updates-2026-08-18"`

  - `"mid-conversation-output-config-2026-07-01"`

  - `"thinking-binding-controls-2026-08-01"`

  - `"mid-conversation-system-clear-at-2026-08-21"`

  - `"compact-2026-09-04"`

  - `"inline-tools-2026-09-15"`

  - `"mcp-client-2026-09-15"`

  - `"ce-plugins-2026-09-01"`

  - `"spend-limit-reads-2026-09-26"`

  - `"telemetry-destinations-2026-08-11"`

  - `"webhooks-2026-10-07"`

  - `"admin-user-sign-out-2026-10-08"`

  - `"message-threads-2026-08-12"`

  - `"analytics-usage-cost-2026-08-24"`

  - `"experimental-claude-tag-2026-10-21"`

  - `"admin-ip-allowlist-2026-10-22"`

  - `"ce-claude-code-managed-settings-2026-10-06"`

  - `"ce-connectors-2026-09-16"`

  - `"ce-project-tags-2026-10-09"`

  - `"efs-2026-10-01"`

  - `"google-managed-data-controls-2026-09-01"`

  - `"mcp-client-2026-11-21"`

  - `"platform-efs-attestation-2026-11-05"`

  - `"resumption-2026-10-08"`

  - `"thinking-display-titles-2026-12-01"`

  - `"user-profiles-billing-2026-10-01"`

#### Body parameters

- `agent: optional BetaManagedAgentsBedrockSessionAgentUpdate or null`

  Agent configuration update. Only `tools` and `mcp_servers` are updatable mid-session. The session must not be running. Null is treated as absent.

  - `mcp_servers: optional array of BetaManagedAgentsGatewayMCPServerParams or null`

    Replacement MCP server list. Full replacement: the provided array becomes the new value. Send an empty array or null to clear; omit to preserve.

    - `BetaManagedAgentsAWSAgentCoreGatewayMCPServerParams object`

      MCP server connection through an Amazon Bedrock AgentCore gateway.

      - `type: "aws_agentcore_gateway"`

      - `gateway_arn: string`

        ARN of the gateway. Each server of an agent names a different gateway.

        minLength: 1, maxLength: 2048, pattern: ^arn:aws:bedrock-agentcore:[a-z]{2}(-[a-z]+)+-[0-9]:[0-9]{12}:gateway/([0-9a-z]-?){1,48}-[0-9a-z]{10}$

      - `name: string`

        Unique name for this server, referenced by mcp_toolset configurations. 1-255 characters.

        minLength: 1, maxLength: 255

  - `tools: optional array of BetaManagedAgentsBedrockAgentToolParams or null`

    Replacement tool list. Full replacement: the provided array becomes the new value. Send an empty array or null to clear; omit to preserve. `web_fetch` and `web_search` are not supported on Amazon Bedrock: a `configs` entry that names either fails with a 400 error.

    - `BetaManagedAgentsAgentToolset20260401Params object`

      Configuration for built-in agent tools. Use this to enable or disable groups of tools available to the agent.

      - `type: "agent_toolset_20260401"`

      - `configs: optional array of BetaManagedAgentsAgentToolConfigParams`

        Per-tool configuration overrides.

        - `BetaManagedAgentsBashToolConfigParams object`

          Configuration override for the bash tool.

          - `type: optional "bash"`

          - `name: "bash"`

            Must be "bash".

          - `enabled: optional boolean or null`

            Whether this tool is enabled and available to Claude. Overrides the default_config setting.

          - `permission_policy: optional BetaManagedAgentsAlwaysAllowPolicy or BetaManagedAgentsAlwaysAskPolicy or BetaManagedAgentsAutoPolicy or null`

            Permission policy for this tool. Controls whether tool calls are auto-approved or require confirmation.

            - `BetaManagedAgentsAlwaysAllowPolicy object`

              Tool calls are automatically approved without user confirmation.

              - `type: "always_allow"`

            - `BetaManagedAgentsAlwaysAskPolicy object`

              Tool calls require user confirmation before execution.

              - `type: "always_ask"`

            - `BetaManagedAgentsAutoPolicy object`

              The server decides each tool call individually: it judges, from the tool, its input, and the session content so far, whether the call is safe to execute or high-risk, and evaluates it to allow when judged safe and to deny when judged high-risk. A call the server cannot reach a judgement on evaluates to ask, or for some causes to deny, for example when the organization is out of credits or has reached a spend limit.

              - `type: "auto"`

        - `BetaManagedAgentsEditToolConfigParams object`

          Configuration override for the edit tool.

          - `type: optional "edit"`

          - `name: "edit"`

            Must be "edit".

          - `enabled: optional boolean or null`

            Whether this tool is enabled and available to Claude. Overrides the default_config setting.

          - `permission_policy: optional BetaManagedAgentsAlwaysAllowPolicy or BetaManagedAgentsAlwaysAskPolicy or BetaManagedAgentsAutoPolicy or null`

            Permission policy for this tool. Controls whether tool calls are auto-approved or require confirmation.

            - `BetaManagedAgentsAlwaysAllowPolicy object`

              Tool calls are automatically approved without user confirmation.

            - `BetaManagedAgentsAlwaysAskPolicy object`

              Tool calls require user confirmation before execution.

            - `BetaManagedAgentsAutoPolicy object`

              The server decides each tool call individually: it judges, from the tool, its input, and the session content so far, whether the call is safe to execute or high-risk, and evaluates it to allow when judged safe and to deny when judged high-risk. A call the server cannot reach a judgement on evaluates to ask, or for some causes to deny, for example when the organization is out of credits or has reached a spend limit.

        - `BetaManagedAgentsReadToolConfigParams object`

          Configuration override for the read tool.

          - `type: optional "read"`

          - `name: "read"`

            Must be "read".

          - `enabled: optional boolean or null`

            Whether this tool is enabled and available to Claude. Overrides the default_config setting.

          - `permission_policy: optional BetaManagedAgentsAlwaysAllowPolicy or BetaManagedAgentsAlwaysAskPolicy or BetaManagedAgentsAutoPolicy or null`

            Permission policy for this tool. Controls whether tool calls are auto-approved or require confirmation.

            - `BetaManagedAgentsAlwaysAllowPolicy object`

              Tool calls are automatically approved without user confirmation.

            - `BetaManagedAgentsAlwaysAskPolicy object`

              Tool calls require user confirmation before execution.

            - `BetaManagedAgentsAutoPolicy object`

              The server decides each tool call individually: it judges, from the tool, its input, and the session content so far, whether the call is safe to execute or high-risk, and evaluates it to allow when judged safe and to deny when judged high-risk. A call the server cannot reach a judgement on evaluates to ask, or for some causes to deny, for example when the organization is out of credits or has reached a spend limit.

        - `BetaManagedAgentsWriteToolConfigParams object`

          Configuration override for the write tool.

          - `type: optional "write"`

          - `name: "write"`

            Must be "write".

          - `enabled: optional boolean or null`

            Whether this tool is enabled and available to Claude. Overrides the default_config setting.

          - `permission_policy: optional BetaManagedAgentsAlwaysAllowPolicy or BetaManagedAgentsAlwaysAskPolicy or BetaManagedAgentsAutoPolicy or null`

            Permission policy for this tool. Controls whether tool calls are auto-approved or require confirmation.

            - `BetaManagedAgentsAlwaysAllowPolicy object`

              Tool calls are automatically approved without user confirmation.

            - `BetaManagedAgentsAlwaysAskPolicy object`

              Tool calls require user confirmation before execution.

            - `BetaManagedAgentsAutoPolicy object`

              The server decides each tool call individually: it judges, from the tool, its input, and the session content so far, whether the call is safe to execute or high-risk, and evaluates it to allow when judged safe and to deny when judged high-risk. A call the server cannot reach a judgement on evaluates to ask, or for some causes to deny, for example when the organization is out of credits or has reached a spend limit.

        - `BetaManagedAgentsGlobToolConfigParams object`

          Configuration override for the glob tool.

          - `type: optional "glob"`

          - `name: "glob"`

            Must be "glob".

          - `enabled: optional boolean or null`

            Whether this tool is enabled and available to Claude. Overrides the default_config setting.

          - `permission_policy: optional BetaManagedAgentsAlwaysAllowPolicy or BetaManagedAgentsAlwaysAskPolicy or BetaManagedAgentsAutoPolicy or null`

            Permission policy for this tool. Controls whether tool calls are auto-approved or require confirmation.

            - `BetaManagedAgentsAlwaysAllowPolicy object`

              Tool calls are automatically approved without user confirmation.

            - `BetaManagedAgentsAlwaysAskPolicy object`

              Tool calls require user confirmation before execution.

            - `BetaManagedAgentsAutoPolicy object`

              The server decides each tool call individually: it judges, from the tool, its input, and the session content so far, whether the call is safe to execute or high-risk, and evaluates it to allow when judged safe and to deny when judged high-risk. A call the server cannot reach a judgement on evaluates to ask, or for some causes to deny, for example when the organization is out of credits or has reached a spend limit.

        - `BetaManagedAgentsGrepToolConfigParams object`

          Configuration override for the grep tool.

          - `type: optional "grep"`

          - `name: "grep"`

            Must be "grep".

          - `enabled: optional boolean or null`

            Whether this tool is enabled and available to Claude. Overrides the default_config setting.

          - `permission_policy: optional BetaManagedAgentsAlwaysAllowPolicy or BetaManagedAgentsAlwaysAskPolicy or BetaManagedAgentsAutoPolicy or null`

            Permission policy for this tool. Controls whether tool calls are auto-approved or require confirmation.

            - `BetaManagedAgentsAlwaysAllowPolicy object`

              Tool calls are automatically approved without user confirmation.

            - `BetaManagedAgentsAlwaysAskPolicy object`

              Tool calls require user confirmation before execution.

            - `BetaManagedAgentsAutoPolicy object`

              The server decides each tool call individually: it judges, from the tool, its input, and the session content so far, whether the call is safe to execute or high-risk, and evaluates it to allow when judged safe and to deny when judged high-risk. A call the server cannot reach a judgement on evaluates to ask, or for some causes to deny, for example when the organization is out of credits or has reached a spend limit.

        - `BetaManagedAgentsWebFetchToolConfigParams object`

          Configuration override for the web_fetch tool.

          - `type: optional "web_fetch"`

          - `name: "web_fetch"`

            Must be "web_fetch".

          - `allowed_domains: optional array of string`

            Only fetch URLs whose host is one of these domains or a subdomain of one. Each entry is a plain hostname like "docs.example.com" (no scheme, port, or path). At most 64 entries; an empty list is rejected (omit the field instead). Cannot be combined with blocked_domains.

          - `blocked_domains: optional array of string`

            Never fetch URLs whose host is one of these domains or a subdomain of one. Each entry is a plain hostname like "ads.example.com" (no scheme, port, or path). At most 64 entries; an empty list is rejected (omit the field instead). Cannot be combined with allowed_domains.

          - `enabled: optional boolean or null`

            Whether this tool is enabled and available to Claude. Overrides the default_config setting.

          - `max_content_tokens: optional number or null`

            Maximum number of tokens of fetched text content to include in context per call. Does not apply to binary content such as PDFs.

            format: int32

          - `permission_policy: optional BetaManagedAgentsAlwaysAllowPolicy or BetaManagedAgentsAlwaysAskPolicy or BetaManagedAgentsAutoPolicy or null`

            Permission policy for this tool. Controls whether tool calls are auto-approved or require confirmation.

            - `BetaManagedAgentsAlwaysAllowPolicy object`

              Tool calls are automatically approved without user confirmation.

            - `BetaManagedAgentsAlwaysAskPolicy object`

              Tool calls require user confirmation before execution.

            - `BetaManagedAgentsAutoPolicy object`

              The server decides each tool call individually: it judges, from the tool, its input, and the session content so far, whether the call is safe to execute or high-risk, and evaluates it to allow when judged safe and to deny when judged high-risk. A call the server cannot reach a judgement on evaluates to ask, or for some causes to deny, for example when the organization is out of credits or has reached a spend limit.

          - `url_sources: optional BetaManagedAgentsWebFetchURLSourcesParams or null`

            Which sources contribute URLs the tool may fetch. Omit to allow every source.

            - `client_tool_results: optional BetaManagedAgentsWebFetchURLSourceToolFilterParams or null`

              Which custom tools' results contribute URLs that may be fetched: "all" (the default), "none", or an only or except list. Each name in a list must be a custom tool in the same tools array.

              - `BetaManagedAgentsWebFetchURLSourceShorthand = "all" or "none"`

                String form of a url_sources value that has no field other than its type: "all" means {"type": "all"} and "none" means {"type": "none"}.

                - `"all"`

                - `"none"`

              - `BetaManagedAgentsWebFetchURLSourceToolFilter = BetaManagedAgentsWebFetchURLSourceAll or BetaManagedAgentsWebFetchURLSourceNone or BetaManagedAgentsWebFetchURLSourceOnly or BetaManagedAgentsWebFetchURLSourceExcept`

                Which tools' results contribute URLs that may be fetched.

                - `BetaManagedAgentsWebFetchURLSourceAll object`

                  Every URL from this source may be fetched. This is the default.

                  - `type: "all"`

                - `BetaManagedAgentsWebFetchURLSourceNone object`

                  This source contributes no URLs that may be fetched.

                  - `type: "none"`

                - `BetaManagedAgentsWebFetchURLSourceOnly object`

                  Only the named tools' results contribute URLs that may be fetched.

                  - `type: "only"`

                  - `tools: array of BetaManagedAgentsWebFetchURLSourceToolReference`

                    The tools whose results contribute. Between 1 and 128 entries, each with a different name. An empty list is rejected; use "none" to allow no tool's results.

                    - `type: "tool_reference"`

                      Must be "tool_reference".

                    - `name: string`

                      Name of the tool. Compared exactly, so upper and lower case letters are different.

                      minLength: 1, maxLength: 128

                - `BetaManagedAgentsWebFetchURLSourceExcept object`

                  Every tool's results contribute URLs that may be fetched, except the named tools' results.

                  - `type: "except"`

                  - `tools: array of BetaManagedAgentsWebFetchURLSourceToolReference`

                    The tools whose results do not contribute. Between 1 and 128 entries, each with a different name. An empty list is rejected; use "all" to leave out no tool's results.

                    - `type: "tool_reference"`

                      Must be "tool_reference".

                    - `name: string`

                      Name of the tool. Compared exactly, so upper and lower case letters are different.

                      minLength: 1, maxLength: 128

            - `server_tool_results: optional BetaManagedAgentsWebFetchURLSourceToolFilterParams or null`

              Which of the web_search and web_fetch tools' results contribute URLs that may be fetched: "all" (the default), "none", or an only or except list. Each name in a list must be "web_search" or "web_fetch".

            - `user_input: optional BetaManagedAgentsWebFetchURLSourceUserInputParams or null`

              Whether URLs in the text of user messages may be fetched: "all" (the default) or "none".

              - `BetaManagedAgentsWebFetchURLSourceShorthand = "all" or "none"`

                String form of a url_sources value that has no field other than its type: "all" means {"type": "all"} and "none" means {"type": "none"}.

              - `BetaManagedAgentsWebFetchURLSourceUserInput = BetaManagedAgentsWebFetchURLSourceAll or BetaManagedAgentsWebFetchURLSourceNone`

                Whether URLs in the text of user messages may be fetched.

                - `BetaManagedAgentsWebFetchURLSourceAll object`

                  Every URL from this source may be fetched. This is the default.

                - `BetaManagedAgentsWebFetchURLSourceNone object`

                  This source contributes no URLs that may be fetched.

        - `BetaManagedAgentsWebSearchToolConfigParams object`

          Configuration override for the web_search tool.

          - `type: optional "web_search"`

          - `name: "web_search"`

            Must be "web_search".

          - `allowed_domains: optional array of string`

            Only return search results whose host is one of these domains or a subdomain of one. Each entry is a plain hostname like "docs.example.com" (no scheme or port; an optional path suffix is accepted). At most 64 entries; an empty list is rejected (omit the field instead). Cannot be combined with blocked_domains.

          - `blocked_domains: optional array of string`

            Never return search results whose host is one of these domains or a subdomain of one. Each entry is a plain hostname like "ads.example.com" (no scheme or port; an optional path suffix is accepted). At most 64 entries; an empty list is rejected (omit the field instead). Cannot be combined with allowed_domains.

          - `enabled: optional boolean or null`

            Whether this tool is enabled and available to Claude. Overrides the default_config setting.

          - `permission_policy: optional BetaManagedAgentsAlwaysAllowPolicy or BetaManagedAgentsAlwaysAskPolicy or BetaManagedAgentsAutoPolicy or null`

            Permission policy for this tool. Controls whether tool calls are auto-approved or require confirmation.

            - `BetaManagedAgentsAlwaysAllowPolicy object`

              Tool calls are automatically approved without user confirmation.

            - `BetaManagedAgentsAlwaysAskPolicy object`

              Tool calls require user confirmation before execution.

            - `BetaManagedAgentsAutoPolicy object`

              The server decides each tool call individually: it judges, from the tool, its input, and the session content so far, whether the call is safe to execute or high-risk, and evaluates it to allow when judged safe and to deny when judged high-risk. A call the server cannot reach a judgement on evaluates to ask, or for some causes to deny, for example when the organization is out of credits or has reached a spend limit.

          - `user_location: optional BetaManagedAgentsUserLocation or null`

            Approximate user location for search result localization.

            - `type: "approximate"`

              Location precision. Only "approximate" is supported.

            - `city: optional string or null`

              City name.

              minLength: 1, maxLength: 255

            - `country: optional string or null`

              Two-letter ISO 3166-1 country code, uppercase.

              pattern: ^[A-Z]{2}$

            - `region: optional string or null`

              Region or state name.

              minLength: 1, maxLength: 255

            - `timezone: optional string or null`

              IANA timezone identifier, e.g. "America/Los_Angeles".

              minLength: 1, maxLength: 255

      - `default_config: optional BetaManagedAgentsAgentToolsetDefaultConfigParams or null`

        Default configuration applied to all tools in this set.

        - `enabled: optional boolean or null`

          Whether tools are enabled and available to Claude by default. Defaults to true if not specified.

        - `permission_policy: optional BetaManagedAgentsAlwaysAllowPolicy or BetaManagedAgentsAlwaysAskPolicy or BetaManagedAgentsAutoPolicy or null`

          Default permission policy for tools. Controls whether tool calls are auto-approved or require confirmation.

          - `BetaManagedAgentsAlwaysAllowPolicy object`

            Tool calls are automatically approved without user confirmation.

          - `BetaManagedAgentsAlwaysAskPolicy object`

            Tool calls require user confirmation before execution.

          - `BetaManagedAgentsAutoPolicy object`

            The server decides each tool call individually: it judges, from the tool, its input, and the session content so far, whether the call is safe to execute or high-risk, and evaluates it to allow when judged safe and to deny when judged high-risk. A call the server cannot reach a judgement on evaluates to ask, or for some causes to deny, for example when the organization is out of credits or has reached a spend limit.

    - `BetaManagedAgentsMCPToolsetParams object`

      Configuration for tools from an MCP server defined in `mcp_servers`.

      - `type: "mcp_toolset"`

      - `mcp_server_name: string`

        Name of the MCP server. Must match a server name from the mcp_servers array. 1-255 characters.

        minLength: 1, maxLength: 255

      - `configs: optional array of BetaManagedAgentsMCPToolConfigParams`

        Per-tool configuration overrides.

        - `name: string`

          Name of the MCP tool to configure. 1-128 characters.

          minLength: 1, maxLength: 128

        - `enabled: optional boolean or null`

          Whether this tool is enabled. Overrides the `default_config` setting.

        - `permission_policy: optional BetaManagedAgentsAlwaysAllowPolicy or BetaManagedAgentsAlwaysAskPolicy or BetaManagedAgentsAutoPolicy or null`

          Permission policy for this tool. Overrides the `default_config` setting.

          - `BetaManagedAgentsAlwaysAllowPolicy object`

            Tool calls are automatically approved without user confirmation.

          - `BetaManagedAgentsAlwaysAskPolicy object`

            Tool calls require user confirmation before execution.

          - `BetaManagedAgentsAutoPolicy object`

            The server decides each tool call individually: it judges, from the tool, its input, and the session content so far, whether the call is safe to execute or high-risk, and evaluates it to allow when judged safe and to deny when judged high-risk. A call the server cannot reach a judgement on evaluates to ask, or for some causes to deny, for example when the organization is out of credits or has reached a spend limit.

      - `default_config: optional BetaManagedAgentsMCPToolsetDefaultConfigParams or null`

        Default configuration for all tools from this server.

        - `enabled: optional boolean or null`

          Whether tools are enabled by default. Defaults to true if not specified.

        - `permission_policy: optional BetaManagedAgentsAlwaysAllowPolicy or BetaManagedAgentsAlwaysAskPolicy or BetaManagedAgentsAutoPolicy or null`

          Default permission policy for tools from this server.

          - `BetaManagedAgentsAlwaysAllowPolicy object`

            Tool calls are automatically approved without user confirmation.

          - `BetaManagedAgentsAlwaysAskPolicy object`

            Tool calls require user confirmation before execution.

          - `BetaManagedAgentsAutoPolicy object`

            The server decides each tool call individually: it judges, from the tool, its input, and the session content so far, whether the call is safe to execute or high-risk, and evaluates it to allow when judged safe and to deny when judged high-risk. A call the server cannot reach a judgement on evaluates to ask, or for some causes to deny, for example when the organization is out of credits or has reached a spend limit.

    - `BetaManagedAgentsCustomToolParams object`

      A custom tool that the API client runs rather than the agent. Calls reach the client as `agent.custom_tool_use` events, and each event says what the client does next. The tool's `permission_policy` sets how the server decides each call: it allows the call (`always_allow`), asks for a `user.tool_confirmation` first (`always_ask`), or judges each call and can allow it, ask or refuse it (`auto`).

      - `type: "custom"`

      - `description: string`

        Description of what the tool does, shown to the agent to help it decide when to use the tool.

        minLength: 1

      - `input_schema: BetaManagedAgentsCustomToolInputSchema`

        JSON Schema defining the expected input parameters for the tool.

        - `type: "object"`

        - `properties: optional map[unknown] or null`

        - `required: optional array of string or null`

      - `name: string`

        Unique name for the tool. 1-128 characters; letters, digits, underscores, and hyphens.

        minLength: 1, maxLength: 128, pattern: ^[a-zA-Z0-9_-]{1,128}$

      - `permission_policy: optional BetaManagedAgentsAlwaysAllowPolicy or BetaManagedAgentsAlwaysAskPolicy or BetaManagedAgentsAutoPolicy or null`

        Permission policy for this tool, evaluated by the server for each call. The decision is in `evaluated_permission` on the call's `agent.custom_tool_use` event. On allow the client runs the tool and sends `user.custom_tool_result`. On ask the client first answers with `user.tool_confirmation` naming the event id and, if it allowed the call, runs the tool and sends `user.custom_tool_result` for the same id. On deny the client does not run the tool: the server closes the call with an error result itself, any result the client sends for that id has no effect, and the agent continues. Defaults to always_allow.

        - `BetaManagedAgentsAlwaysAllowPolicy object`

          Tool calls are automatically approved without user confirmation.

        - `BetaManagedAgentsAlwaysAskPolicy object`

          Tool calls require user confirmation before execution.

        - `BetaManagedAgentsAutoPolicy object`

          The server decides each tool call individually: it judges, from the tool, its input, and the session content so far, whether the call is safe to execute or high-risk, and evaluates it to allow when judged safe and to deny when judged high-risk. A call the server cannot reach a judgement on evaluates to ask, or for some causes to deny, for example when the organization is out of credits or has reached a spend limit.

    - `BetaManagedAgentsMemoryToolset20261030Params object`

      Gives an agent the memory tools, through which it reads and writes the memory stores attached to its session. An entry with `type` alone enables every memory tool with `always_allow`.

      A thread is offered a memory tool only if its own agent's entry enables it and the session has a `memory_store` resource. A writing tool also needs a store attached `read_write`.

      - `type: "memory_toolset_20261030"`

      - `configs: optional array of BetaManagedAgentsMemoryToolConfigParams or null`

        Per-tool configuration overrides. Null is treated as an empty array.

        - `type: optional BetaManagedAgentsMemoryToolName`

          Optional. Must equal `name`.

          - `"memory_list"`

          - `"memory_read"`

          - `"memory_search"`

          - `"memory_write"`

          - `"memory_str_replace"`

          - `"memory_append"`

          - `"memory_delete"`

        - `name: BetaManagedAgentsMemoryToolName`

          The memory tool this entry configures. At most one entry per tool.

        - `enabled: optional boolean or null`

          Whether this tool is enabled and available to Claude. Overrides the default_config setting.

        - `permission_policy: optional BetaManagedAgentsAlwaysAllowPolicy or BetaManagedAgentsAlwaysAskPolicy or BetaManagedAgentsAutoPolicy or null`

          Permission policy for this tool. Overrides the default_config setting.

          - `BetaManagedAgentsAlwaysAllowPolicy object`

            Tool calls are automatically approved without user confirmation.

          - `BetaManagedAgentsAlwaysAskPolicy object`

            Tool calls require user confirmation before execution.

          - `BetaManagedAgentsAutoPolicy object`

            The server decides each tool call individually: it judges, from the tool, its input, and the session content so far, whether the call is safe to execute or high-risk, and evaluates it to allow when judged safe and to deny when judged high-risk. A call the server cannot reach a judgement on evaluates to ask, or for some causes to deny, for example when the organization is out of credits or has reached a spend limit.

      - `default_config: optional BetaManagedAgentsAgentToolsetDefaultConfigParams or null`

        Default configuration applied to all tools in this set. Defaults: `enabled` true, `permission_policy` `always_allow`.

- `budget: optional BetaManagedAgentsBudgetLimit or null`

  Enforced spend ceiling for the session. Set an object to replace the budget of a session that was created with one, or `null` to remove it; omit this field to keep the budget. A budget cannot be added to a session created without one, and a removed budget cannot be re-added. You can change the budget until the session is terminated. An object fails with a 400 error if its `max_list_cost` is at or below the session's consumed list cost, or if the session has used a model that has no list price. `null` skips those two checks, and changes nothing on a session that has no budget. A change restarts the work that the budget stopped, with no new event from the client. In a session that has an `s3_mount` or `s3_object` resource, restarting the work also starts the sandbox if none is running. If the sandbox does not start, the update still succeeds. In such a session, `session.error` events report a failed mount or copy, or a `working_directory` that cannot be created, and can report other causes. If the service does not support this field, the request fails with a 400 error that names `budget`, even with `null`, and nothing is saved. A retry does not help. To make the other changes, send the request again without this field. The session's budget then stays as it was.

  - `type: "limit"`

  - `max_list_cost: BetaMonetaryAmount`

    Maximum list cost the session may accrue. List price is used regardless of any negotiated discount, so the cap fires at or before the actual charge.

    - `amount: string`

      Amount in minor units of the currency, as an integer decimal string with no leading zeros: "2500" is $25.00 and "50" is fifty cents. A string rather than a number so no float rounding is ever applied.

      maxLength: 19, pattern: ^(0|[1-9]\d*)$

    - `currency: BetaCurrency`

      Uppercase ISO-4217 currency code. `USD` is the only currency currently supported; the accepted set is closed and grows only when a new currency is priced.

- `metadata: optional map[string] or null`

  Changes to the metadata. Set a key to a string to add or replace it, or to null to delete it. Omit this field to keep the metadata as it is. Do not set the whole field to null. It does not clear the metadata: the service either ignores the null or fails the request with a 400 error and saves nothing. To clear the metadata, set each key to null.

- `title: optional string or null`

  Human-readable session title. Null leaves the title unchanged.

  minLength: 1, maxLength: 500

#### Returns

- `BetaManagedAgentsBedrockSession object`

  A Managed Agents `session` on Amazon Bedrock.

  - `type: "session"`

  - `id: string`

    Unique identifier of the session.

    maxLength: 64, pattern: ^sesn_(local_)?01[1-9A-HJ-NP-Za-km-z]{22,}$

  - `agent: BetaManagedAgentsBedrockSessionAgent`

    The session's copy of its agent.

    - `type: "agent"`

    - `id: string`

      Unique identifier of the agent.

    - `description: string or null`

      Description of what the agent does. Null if unset.

    - `mcp_servers: array of BetaManagedAgentsGatewayMCPServer`

      MCP servers the agent connects to.

      - `BetaManagedAgentsAWSAgentCoreGatewayMCPServer object`

        MCP server connection through an Amazon Bedrock AgentCore gateway as returned in API responses.

        - `type: "aws_agentcore_gateway"`

        - `gateway_arn: string`

          ARN of the gateway.

        - `name: string`

          Unique name of this server, referenced by mcp_toolset configurations.

    - `model: BetaManagedAgentsModelConfig`

      Model the agent uses.

      - `id: BetaManagedAgentsModel`

        The model that will power your agent.

        See [models](https://docs.anthropic.com/en/docs/models-overview) for additional details and options.

        - `"claude-opus-5-6"`

          Powerful intelligence for coding, knowledge work, and long-running agents

        - `"claude-sonnet-5-6"`

          Efficient model for coding and agents

        - `"claude-fable-5-2"`

          Built for the most ambitious work in coding, enterprise workflows, and the sciences

        - `"claude-haiku-5-5"`

          Fastest model for high-volume, real-time tasks

        - `"claude-sonnet-5-5"`

          Efficient model for coding and agents

        - `"claude-opus-5-5"`

          Powerful intelligence for coding, knowledge work, and long-running agents

        - `"claude-fable-5-1"`

          Frontier intelligence for ambitious tasks across coding, scientific discovery, and enterprise workflows

        - `"claude-sonnet-5"`

          Efficient model for coding and agents

        - `"claude-fable-5"`

          Next generation of intelligence for the hardest knowledge work and coding problems

        - `"claude-opus-5"`

          Powerful intelligence for long-running agents and coding

        - `"claude-opus-4-8"`

          Powerful intelligence for long-running agents and coding

        - `"claude-opus-4-7"`

          Powerful intelligence for long-running agents and coding

        - `"claude-opus-4-6"`

          Powerful intelligence for long-running agents and coding

        - `"claude-sonnet-4-6"`

          Best combination of speed and intelligence

        - `"claude-haiku-4-5"`

        - `"claude-haiku-4-5-20251001"`

        - `"claude-opus-4-5"`

          **Deprecated**: Will reach end-of-life on January 22, 2027. Please migrate to claude-opus-5-5. Visit https://docs.anthropic.com/en/docs/resources/model-deprecations for more information.

          Powerful intelligence for long-running agents and coding

        - `"claude-opus-4-5-20251101"`

          **Deprecated**: Will reach end-of-life on January 22, 2027. Please migrate to claude-opus-5-5. Visit https://docs.anthropic.com/en/docs/resources/model-deprecations for more information.

          Powerful intelligence for long-running agents and coding

        - `string`

      - `effort: optional BetaManagedAgentsEffortLow or BetaManagedAgentsEffortMedium or BetaManagedAgentsEffortHigh or 2 more`

        How hard Claude works on each inference call. One of `low`, `medium`, `high`, `xhigh`, `max`. Always present; resolved to the per-model default at save time when not supplied.

        - `BetaManagedAgentsEffortLow object`

          Low effort. Favors latency over reasoning depth.

          - `type: "low"`

        - `BetaManagedAgentsEffortMedium object`

          Medium effort. Balances latency and reasoning depth.

          - `type: "medium"`

        - `BetaManagedAgentsEffortHigh object`

          High effort. Favors reasoning depth.

          - `type: "high"`

        - `BetaManagedAgentsEffortXHigh object`

          Extra-high effort. Not all models accept this level.

          - `type: "xhigh"`

        - `BetaManagedAgentsEffortMax object`

          Maximum effort. Favors reasoning depth over latency.

          - `type: "max"`

      - `inference_geo: optional string`

        Geographic region for model inference. When unset, requests fall through to the workspace's default_inference_geo.

      - `speed: optional "standard" or "fast"`

        Inference speed mode. `fast` provides significantly faster output token generation at premium pricing. Defaults to `standard`. Not all models support `fast`; invalid combinations are rejected at create time.

        - `"standard"`

        - `"fast"`

    - `multiagent: BetaManagedAgentsBedrockSessionMultiagent or null`

      Resolved multiagent orchestration configuration. Null when the agent is single-threaded.

      - `BetaManagedAgentsBedrockSessionMultiagentCoordinator object`

        Resolved coordinator topology with full agent definitions for each roster member.

        - `type: "coordinator"`

        - `agents: array of BetaManagedAgentsBedrockSessionRosterEntry`

          Full `agent` definitions the coordinator may spawn as session threads.

          - `BetaManagedAgentsBedrockSessionThreadAgent object`

            Resolved `agent` definition for a single `session_thread` on Amazon Bedrock. Snapshot of the agent at thread creation time. The multiagent roster is not repeated here; read it from the session's `agent`.

            - `type: "agent"`

            - `id: string`

              Unique identifier of the agent.

            - `description: string or null`

              Description of what the agent does. Null if unset.

            - `mcp_servers: array of BetaManagedAgentsGatewayMCPServer`

              MCP servers the agent connects to.

              - `BetaManagedAgentsAWSAgentCoreGatewayMCPServer object`

                MCP server connection through an Amazon Bedrock AgentCore gateway as returned in API responses.

            - `model: BetaManagedAgentsModelConfig`

              Model the agent uses.

            - `name: string`

              Human-readable name of the agent.

            - `skills: array of BetaManagedAgentsSandboxSkill`

              Folders of skills available to the agent, with `{session_id}` filled in.

              - `BetaManagedAgentsSandboxPathSkill object`

                A folder in the session's sandbox that contains skills, as returned in API responses.

                - `type: "sandbox_path"`

                - `path: string`

                  Absolute path of the folder.

              - `BetaManagedAgentsS3MountSkill object`

                An S3 folder that contains skills, as returned in API responses.

                - `type: "s3_mount"`

                - `mount_path: string`

                  Where the folder is mounted in the sandbox.

                - `region: string`

                  AWS Region of the bucket.

                - `s3_uri: string`

                  The S3 folder, with exactly one trailing `/`. `{session_id}` is returned as written.

            - `system: string or null`

              System prompt. Null if unset.

            - `tools: array of BetaManagedAgentsBedrockAgentTool`

              Tool configurations available to the agent.

              - `BetaManagedAgentsAgentToolset20260401 object`

                - `type: "agent_toolset_20260401"`

                - `configs: array of BetaManagedAgentsAgentToolConfig`

                  - `BetaManagedAgentsBashToolConfig object`

                    Configuration for the bash tool.

                    - `type: "bash"`

                    - `enabled: boolean`

                    - `name: "bash"`

                    - `permission_policy: BetaManagedAgentsAlwaysAllowPolicy or BetaManagedAgentsAlwaysAskPolicy or BetaManagedAgentsAutoPolicy`

                      Permission policy for tool execution.

                      - `BetaManagedAgentsAlwaysAllowPolicy object`

                        Tool calls are automatically approved without user confirmation.

                        - `type: "always_allow"`

                      - `BetaManagedAgentsAlwaysAskPolicy object`

                        Tool calls require user confirmation before execution.

                        - `type: "always_ask"`

                      - `BetaManagedAgentsAutoPolicy object`

                        The server decides each tool call individually: it judges, from the tool, its input, and the session content so far, whether the call is safe to execute or high-risk, and evaluates it to allow when judged safe and to deny when judged high-risk. A call the server cannot reach a judgement on evaluates to ask, or for some causes to deny, for example when the organization is out of credits or has reached a spend limit.

                        - `type: "auto"`

                  - `BetaManagedAgentsEditToolConfig object`

                    Configuration for the edit tool.

                    - `type: "edit"`

                    - `enabled: boolean`

                    - `name: "edit"`

                    - `permission_policy: BetaManagedAgentsAlwaysAllowPolicy or BetaManagedAgentsAlwaysAskPolicy or BetaManagedAgentsAutoPolicy`

                      Permission policy for tool execution.

                      - `BetaManagedAgentsAlwaysAllowPolicy object`

                        Tool calls are automatically approved without user confirmation.

                      - `BetaManagedAgentsAlwaysAskPolicy object`

                        Tool calls require user confirmation before execution.

                      - `BetaManagedAgentsAutoPolicy object`

                        The server decides each tool call individually: it judges, from the tool, its input, and the session content so far, whether the call is safe to execute or high-risk, and evaluates it to allow when judged safe and to deny when judged high-risk. A call the server cannot reach a judgement on evaluates to ask, or for some causes to deny, for example when the organization is out of credits or has reached a spend limit.

                  - `BetaManagedAgentsReadToolConfig object`

                    Configuration for the read tool.

                    - `type: "read"`

                    - `enabled: boolean`

                    - `name: "read"`

                    - `permission_policy: BetaManagedAgentsAlwaysAllowPolicy or BetaManagedAgentsAlwaysAskPolicy or BetaManagedAgentsAutoPolicy`

                      Permission policy for tool execution.

                      - `BetaManagedAgentsAlwaysAllowPolicy object`

                        Tool calls are automatically approved without user confirmation.

                      - `BetaManagedAgentsAlwaysAskPolicy object`

                        Tool calls require user confirmation before execution.

                      - `BetaManagedAgentsAutoPolicy object`

                        The server decides each tool call individually: it judges, from the tool, its input, and the session content so far, whether the call is safe to execute or high-risk, and evaluates it to allow when judged safe and to deny when judged high-risk. A call the server cannot reach a judgement on evaluates to ask, or for some causes to deny, for example when the organization is out of credits or has reached a spend limit.

                  - `BetaManagedAgentsWriteToolConfig object`

                    Configuration for the write tool.

                    - `type: "write"`

                    - `enabled: boolean`

                    - `name: "write"`

                    - `permission_policy: BetaManagedAgentsAlwaysAllowPolicy or BetaManagedAgentsAlwaysAskPolicy or BetaManagedAgentsAutoPolicy`

                      Permission policy for tool execution.

                      - `BetaManagedAgentsAlwaysAllowPolicy object`

                        Tool calls are automatically approved without user confirmation.

                      - `BetaManagedAgentsAlwaysAskPolicy object`

                        Tool calls require user confirmation before execution.

                      - `BetaManagedAgentsAutoPolicy object`

                        The server decides each tool call individually: it judges, from the tool, its input, and the session content so far, whether the call is safe to execute or high-risk, and evaluates it to allow when judged safe and to deny when judged high-risk. A call the server cannot reach a judgement on evaluates to ask, or for some causes to deny, for example when the organization is out of credits or has reached a spend limit.

                  - `BetaManagedAgentsGlobToolConfig object`

                    Configuration for the glob tool.

                    - `type: "glob"`

                    - `enabled: boolean`

                    - `name: "glob"`

                    - `permission_policy: BetaManagedAgentsAlwaysAllowPolicy or BetaManagedAgentsAlwaysAskPolicy or BetaManagedAgentsAutoPolicy`

                      Permission policy for tool execution.

                      - `BetaManagedAgentsAlwaysAllowPolicy object`

                        Tool calls are automatically approved without user confirmation.

                      - `BetaManagedAgentsAlwaysAskPolicy object`

                        Tool calls require user confirmation before execution.

                      - `BetaManagedAgentsAutoPolicy object`

                        The server decides each tool call individually: it judges, from the tool, its input, and the session content so far, whether the call is safe to execute or high-risk, and evaluates it to allow when judged safe and to deny when judged high-risk. A call the server cannot reach a judgement on evaluates to ask, or for some causes to deny, for example when the organization is out of credits or has reached a spend limit.

                  - `BetaManagedAgentsGrepToolConfig object`

                    Configuration for the grep tool.

                    - `type: "grep"`

                    - `enabled: boolean`

                    - `name: "grep"`

                    - `permission_policy: BetaManagedAgentsAlwaysAllowPolicy or BetaManagedAgentsAlwaysAskPolicy or BetaManagedAgentsAutoPolicy`

                      Permission policy for tool execution.

                      - `BetaManagedAgentsAlwaysAllowPolicy object`

                        Tool calls are automatically approved without user confirmation.

                      - `BetaManagedAgentsAlwaysAskPolicy object`

                        Tool calls require user confirmation before execution.

                      - `BetaManagedAgentsAutoPolicy object`

                        The server decides each tool call individually: it judges, from the tool, its input, and the session content so far, whether the call is safe to execute or high-risk, and evaluates it to allow when judged safe and to deny when judged high-risk. A call the server cannot reach a judgement on evaluates to ask, or for some causes to deny, for example when the organization is out of credits or has reached a spend limit.

                  - `BetaManagedAgentsWebFetchToolConfig object`

                    Configuration for the web_fetch tool.

                    - `type: "web_fetch"`

                    - `enabled: boolean`

                    - `name: "web_fetch"`

                    - `permission_policy: BetaManagedAgentsAlwaysAllowPolicy or BetaManagedAgentsAlwaysAskPolicy or BetaManagedAgentsAutoPolicy`

                      Permission policy for tool execution.

                      - `BetaManagedAgentsAlwaysAllowPolicy object`

                        Tool calls are automatically approved without user confirmation.

                      - `BetaManagedAgentsAlwaysAskPolicy object`

                        Tool calls require user confirmation before execution.

                      - `BetaManagedAgentsAutoPolicy object`

                        The server decides each tool call individually: it judges, from the tool, its input, and the session content so far, whether the call is safe to execute or high-risk, and evaluates it to allow when judged safe and to deny when judged high-risk. A call the server cannot reach a judgement on evaluates to ask, or for some causes to deny, for example when the organization is out of credits or has reached a spend limit.

                    - `url_sources: BetaManagedAgentsWebFetchURLSources or null`

                      Which sources contribute URLs the tool may fetch, always in the object form. Null when not set, which allows every source.

                      - `client_tool_results: BetaManagedAgentsWebFetchURLSourceToolFilter or null`

                        Which custom tools' results contribute URLs that may be fetched. Null when not set, which allows every custom tool's results.

                        - `BetaManagedAgentsWebFetchURLSourceAll object`

                          Every URL from this source may be fetched. This is the default.

                          - `type: "all"`

                        - `BetaManagedAgentsWebFetchURLSourceNone object`

                          This source contributes no URLs that may be fetched.

                          - `type: "none"`

                        - `BetaManagedAgentsWebFetchURLSourceOnly object`

                          Only the named tools' results contribute URLs that may be fetched.

                          - `type: "only"`

                          - `tools: array of BetaManagedAgentsWebFetchURLSourceToolReference`

                            The tools whose results contribute. Between 1 and 128 entries, each with a different name. An empty list is rejected; use "none" to allow no tool's results.

                            - `type: "tool_reference"`

                              Must be "tool_reference".

                            - `name: string`

                              Name of the tool. Compared exactly, so upper and lower case letters are different.

                              minLength: 1, maxLength: 128

                        - `BetaManagedAgentsWebFetchURLSourceExcept object`

                          Every tool's results contribute URLs that may be fetched, except the named tools' results.

                          - `type: "except"`

                          - `tools: array of BetaManagedAgentsWebFetchURLSourceToolReference`

                            The tools whose results do not contribute. Between 1 and 128 entries, each with a different name. An empty list is rejected; use "all" to leave out no tool's results.

                            - `type: "tool_reference"`

                              Must be "tool_reference".

                            - `name: string`

                              Name of the tool. Compared exactly, so upper and lower case letters are different.

                              minLength: 1, maxLength: 128

                      - `server_tool_results: BetaManagedAgentsWebFetchURLSourceToolFilter or null`

                        Which of the web_search and web_fetch tools' results contribute URLs that may be fetched. Null when not set, which allows both.

                      - `user_input: BetaManagedAgentsWebFetchURLSourceUserInput or null`

                        Whether URLs in the text of user messages may be fetched. Null when not set, which allows them.

                        - `BetaManagedAgentsWebFetchURLSourceAll object`

                          Every URL from this source may be fetched. This is the default.

                        - `BetaManagedAgentsWebFetchURLSourceNone object`

                          This source contributes no URLs that may be fetched.

                    - `allowed_domains: optional array of string`

                    - `blocked_domains: optional array of string`

                    - `max_content_tokens: optional number or null`

                      format: int32

                  - `BetaManagedAgentsWebSearchToolConfig object`

                    Configuration for the web_search tool.

                    - `type: "web_search"`

                    - `enabled: boolean`

                    - `name: "web_search"`

                    - `permission_policy: BetaManagedAgentsAlwaysAllowPolicy or BetaManagedAgentsAlwaysAskPolicy or BetaManagedAgentsAutoPolicy`

                      Permission policy for tool execution.

                      - `BetaManagedAgentsAlwaysAllowPolicy object`

                        Tool calls are automatically approved without user confirmation.

                      - `BetaManagedAgentsAlwaysAskPolicy object`

                        Tool calls require user confirmation before execution.

                      - `BetaManagedAgentsAutoPolicy object`

                        The server decides each tool call individually: it judges, from the tool, its input, and the session content so far, whether the call is safe to execute or high-risk, and evaluates it to allow when judged safe and to deny when judged high-risk. A call the server cannot reach a judgement on evaluates to ask, or for some causes to deny, for example when the organization is out of credits or has reached a spend limit.

                    - `allowed_domains: optional array of string`

                    - `blocked_domains: optional array of string`

                    - `user_location: optional BetaManagedAgentsUserLocation or null`

                      Approximate user location for search result localization.

                      - `type: "approximate"`

                        Location precision. Only "approximate" is supported.

                      - `city: optional string or null`

                        City name.

                        minLength: 1, maxLength: 255

                      - `country: optional string or null`

                        Two-letter ISO 3166-1 country code, uppercase.

                        pattern: ^[A-Z]{2}$

                      - `region: optional string or null`

                        Region or state name.

                        minLength: 1, maxLength: 255

                      - `timezone: optional string or null`

                        IANA timezone identifier, e.g. "America/Los_Angeles".

                        minLength: 1, maxLength: 255

                - `default_config: BetaManagedAgentsAgentToolsetDefaultConfig`

                  Resolved default configuration for agent tools.

                  - `enabled: boolean`

                  - `permission_policy: BetaManagedAgentsAlwaysAllowPolicy or BetaManagedAgentsAlwaysAskPolicy or BetaManagedAgentsAutoPolicy`

                    Permission policy for tool execution.

                    - `BetaManagedAgentsAlwaysAllowPolicy object`

                      Tool calls are automatically approved without user confirmation.

                    - `BetaManagedAgentsAlwaysAskPolicy object`

                      Tool calls require user confirmation before execution.

                    - `BetaManagedAgentsAutoPolicy object`

                      The server decides each tool call individually: it judges, from the tool, its input, and the session content so far, whether the call is safe to execute or high-risk, and evaluates it to allow when judged safe and to deny when judged high-risk. A call the server cannot reach a judgement on evaluates to ask, or for some causes to deny, for example when the organization is out of credits or has reached a spend limit.

              - `BetaManagedAgentsMCPToolset object`

                - `type: "mcp_toolset"`

                - `configs: array of BetaManagedAgentsMCPToolConfig`

                  - `enabled: boolean`

                  - `name: string`

                  - `permission_policy: BetaManagedAgentsAlwaysAllowPolicy or BetaManagedAgentsAlwaysAskPolicy or BetaManagedAgentsAutoPolicy`

                    Permission policy for tool execution.

                    - `BetaManagedAgentsAlwaysAllowPolicy object`

                      Tool calls are automatically approved without user confirmation.

                    - `BetaManagedAgentsAlwaysAskPolicy object`

                      Tool calls require user confirmation before execution.

                    - `BetaManagedAgentsAutoPolicy object`

                      The server decides each tool call individually: it judges, from the tool, its input, and the session content so far, whether the call is safe to execute or high-risk, and evaluates it to allow when judged safe and to deny when judged high-risk. A call the server cannot reach a judgement on evaluates to ask, or for some causes to deny, for example when the organization is out of credits or has reached a spend limit.

                - `default_config: BetaManagedAgentsMCPToolsetDefaultConfig`

                  Resolved default configuration for all tools from an MCP server.

                  - `enabled: boolean`

                  - `permission_policy: BetaManagedAgentsAlwaysAllowPolicy or BetaManagedAgentsAlwaysAskPolicy or BetaManagedAgentsAutoPolicy`

                    Permission policy for tool execution.

                    - `BetaManagedAgentsAlwaysAllowPolicy object`

                      Tool calls are automatically approved without user confirmation.

                    - `BetaManagedAgentsAlwaysAskPolicy object`

                      Tool calls require user confirmation before execution.

                    - `BetaManagedAgentsAutoPolicy object`

                      The server decides each tool call individually: it judges, from the tool, its input, and the session content so far, whether the call is safe to execute or high-risk, and evaluates it to allow when judged safe and to deny when judged high-risk. A call the server cannot reach a judgement on evaluates to ask, or for some causes to deny, for example when the organization is out of credits or has reached a spend limit.

                - `mcp_server_name: string`

              - `BetaManagedAgentsCustomTool object`

                A custom tool as returned in API responses.

                - `type: "custom"`

                - `description: string`

                - `input_schema: BetaManagedAgentsCustomToolInputSchema`

                  JSON Schema for custom tool input parameters.

                  - `type: "object"`

                  - `properties: optional map[unknown] or null`

                  - `required: optional array of string or null`

                - `name: string`

                - `permission_policy: optional BetaManagedAgentsAlwaysAllowPolicy or BetaManagedAgentsAlwaysAskPolicy or BetaManagedAgentsAutoPolicy`

                  Permission policy for this tool. Can be absent when none was set, which means always_allow.

                  - `BetaManagedAgentsAlwaysAllowPolicy object`

                    Tool calls are automatically approved without user confirmation.

                  - `BetaManagedAgentsAlwaysAskPolicy object`

                    Tool calls require user confirmation before execution.

                  - `BetaManagedAgentsAutoPolicy object`

                    The server decides each tool call individually: it judges, from the tool, its input, and the session content so far, whether the call is safe to execute or high-risk, and evaluates it to allow when judged safe and to deny when judged high-risk. A call the server cannot reach a judgement on evaluates to ask, or for some causes to deny, for example when the organization is out of credits or has reached a spend limit.

              - `BetaManagedAgentsMemoryToolset20261030 object`

                The memory toolset of an agent, with every default filled in.

                - `type: "memory_toolset_20261030"`

                - `configs: array of BetaManagedAgentsMemoryToolConfig`

                  The entries the request sent, in its order. Empty if it sent none.

                  - `type: BetaManagedAgentsMemoryToolName`

                    The same value as `name`.

                    - `"memory_list"`

                    - `"memory_read"`

                    - `"memory_search"`

                    - `"memory_write"`

                    - `"memory_str_replace"`

                    - `"memory_append"`

                    - `"memory_delete"`

                  - `enabled: boolean`

                  - `name: BetaManagedAgentsMemoryToolName`

                    Memory tool identifier. `memory_list`, `memory_read` and `memory_search` read. `memory_write`, `memory_str_replace`, `memory_append` and `memory_delete` write.

                  - `permission_policy: BetaManagedAgentsAlwaysAllowPolicy or BetaManagedAgentsAlwaysAskPolicy or BetaManagedAgentsAutoPolicy`

                    Permission policy for tool execution.

                    - `BetaManagedAgentsAlwaysAllowPolicy object`

                      Tool calls are automatically approved without user confirmation.

                    - `BetaManagedAgentsAlwaysAskPolicy object`

                      Tool calls require user confirmation before execution.

                    - `BetaManagedAgentsAutoPolicy object`

                      The server decides each tool call individually: it judges, from the tool, its input, and the session content so far, whether the call is safe to execute or high-risk, and evaluates it to allow when judged safe and to deny when judged high-risk. A call the server cannot reach a judgement on evaluates to ask, or for some causes to deny, for example when the organization is out of credits or has reached a spend limit.

                - `default_config: BetaManagedAgentsAgentToolsetDefaultConfig`

                  Resolved default configuration for agent tools.

            - `version: number`

              Version of the agent the snapshot was taken from.

              format: int32

    - `name: string`

      Human-readable name of the agent.

    - `skills: array of BetaManagedAgentsSandboxSkill`

      Folders of skills available to the agent, with `{session_id}` filled in.

      - `BetaManagedAgentsSandboxPathSkill object`

        A folder in the session's sandbox that contains skills, as returned in API responses.

      - `BetaManagedAgentsS3MountSkill object`

        An S3 folder that contains skills, as returned in API responses.

    - `system: string or null`

      System prompt. Null if unset.

    - `tools: array of BetaManagedAgentsBedrockAgentTool`

      Tool configurations available to the agent.

      - `BetaManagedAgentsAgentToolset20260401 object`

      - `BetaManagedAgentsMCPToolset object`

      - `BetaManagedAgentsCustomTool object`

        A custom tool as returned in API responses.

      - `BetaManagedAgentsMemoryToolset20261030 object`

        The memory toolset of an agent, with every default filled in.

    - `version: number`

      Version of the agent the session was created from.

      format: int32

  - `archived_at: string or null`

    When the session was archived. Null if not archived.

    format: date-time

  - `budget: BetaManagedAgentsBudgetLimit or null`

    The session's enforced spend ceiling, or null when no budget is set. The field can also be absent: read that as no budget.

    - `type: "limit"`

    - `max_list_cost: BetaMonetaryAmount`

      Maximum list cost the session may accrue. List price is used regardless of any negotiated discount, so the cap fires at or before the actual charge.

      - `amount: string`

        Amount in minor units of the currency, as an integer decimal string with no leading zeros: "2500" is $25.00 and "50" is fifty cents. A string rather than a number so no float rounding is ever applied.

        maxLength: 19, pattern: ^(0|[1-9]\d*)$

      - `currency: BetaCurrency`

        Uppercase ISO-4217 currency code. `USD` is the only currency currently supported; the accepted set is closed and grows only when a new currency is priced.

  - `created_at: string`

    When the session was created.

    format: date-time

  - `created_by: BetaManagedAgentsCallerIdentity or null`

    The caller that created the session. Null when no creator was recorded.

    - `BetaManagedAgentsPersonActor object`

      A person who signed in through an identity provider.

      - `type: "person_actor"`

      - `issuer: string`

        The person's identity provider.

        maxLength: 512

      - `subject: string`

        The person's subject at that identity provider.

        maxLength: 1024

    - `BetaManagedAgentsRoleActor object`

      An IAM role.

      - `type: "role_actor"`

      - `arn: string`

        The IAM role's ARN.

        maxLength: 768

      - `role_id: string`

        The IAM role's unique ID.

        maxLength: 128

    - `BetaManagedAgentsIAMUserActor object`

      An IAM user.

      - `type: "iam_user_actor"`

      - `arn: string`

        The IAM user's ARN at the time of the request. Renaming the user changes its ARN and not its ID.

        maxLength: 768

      - `iam_user_id: string`

        The IAM user's unique ID.

        maxLength: 128

    - `BetaManagedAgentsRootUserActor object`

      The root user of an AWS account.

      - `type: "root_user_actor"`

      - `arn: string`

        The root user's ARN.

        maxLength: 768

  - `environment_id: string`

    ARN of the sandbox where the session's built-in tools run.

  - `metadata: map[string]`

    Arbitrary key-value metadata.

  - `outcome_evaluations: array of BetaManagedAgentsOutcomeEvaluationResource`

    Per-outcome evaluation state. Amazon Bedrock does not support outcomes, so the list is empty unless the session already holds one.

    - `type: "outcome_evaluation"`

    - `completed_at: string or null`

      When the outcome reached a terminal result. Null while `pending`/`running`/`evaluating`.

      format: date-time

    - `description: string`

      What the agent should produce.

    - `explanation: string or null`

      Grader's verdict text from the most recent evaluation. For `satisfied`, explains why criteria are met; for `needs_revision` (intermediate), what's missing; for `failed`, why unrecoverable.

    - `iteration: number`

      0-indexed revision cycle the outcome is currently on.

      format: int32

    - `outcome_id: string`

      Server-generated outc_ ID for this outcome.

    - `result: string`

      Current evaluation state. `pending` before the agent begins work; `running` while producing or revising; `evaluating` while the grader scores; `satisfied`/`max_iterations_reached`/`failed`/`interrupted` are terminal.

  - `resource_arn: string or null`

    ARN of the session itself, not of an IAM role. It never changes. Null for a session that was created without one.

    maxLength: 512

  - `resources: array of BetaManagedAgentsBedrockSessionResource`

    Resources of the session's sandbox. They cannot be changed after the session is created.

    - `BetaManagedAgentsBedrockMemoryStoreResource object`

      A memory store attached to an agent session on Amazon Bedrock. `name` and `description` are copied from the memory store when the session is created.

      - `type: "memory_store"`

      - `id: string`

        Unique identifier of the resource.

        pattern: ^sesrsc_(local_)?01[1-9A-HJ-NP-Za-km-z]{22}$

      - `access: "read_write" or "read_only"`

        Access mode for the store. `read_write` if the request didn't set it.

        - `"read_write"`

        - `"read_only"`

      - `created_at: string`

        When the resource was created.

        format: date-time

      - `description: string`

        Description of the memory store when the session was created. Empty string when the store has none.

      - `instructions: string or null`

        Per-attachment guidance for the agent on how to use this store. Null if unset.

      - `memory_store_id: string`

        ID of the attached memory store (`memstore_...`).

      - `name: string`

        Display name of the memory store when the session was created.

      - `updated_at: string`

        When the resource was last updated.

        format: date-time

    - `BetaManagedAgentsS3MountResource object`

      An S3 folder mounted into the session's sandbox.

      - `type: "s3_mount"`

      - `id: string`

        Unique identifier of the resource.

        pattern: ^sesrsc_(local_)?01[1-9A-HJ-NP-Za-km-z]{22}$

      - `created_at: string`

        When the resource was created.

        format: date-time

      - `description: string or null`

        What the folder holds. Null if unset.

      - `instructions: string or null`

        How the agent should use the folder. Null if unset.

      - `is_output: boolean`

        Whether the agent writes finished work here.

      - `mount_as: "read_write" or "read_only"`

        The mode the folder is mounted in each time the sandbox starts, as set when the session was created. It does not report the folder's current mode.

        - `"read_write"`

        - `"read_only"`

      - `mount_path: string`

        Where the folder is mounted in the sandbox.

      - `region: string`

        AWS Region of the bucket.

      - `s3_uri: string`

        The S3 folder, with `{session_id}` filled in and exactly one trailing `/`.

      - `updated_at: string`

        When the resource was last updated.

        format: date-time

    - `BetaManagedAgentsS3ObjectResource object`

      One S3 object copied into the session's sandbox.

      - `type: "s3_object"`

      - `id: string`

        Unique identifier of the resource.

        pattern: ^sesrsc_(local_)?01[1-9A-HJ-NP-Za-km-z]{22}$

      - `created_at: string`

        When the resource was created.

        format: date-time

      - `description: string or null`

        What the file holds. Null if unset.

      - `instructions: string or null`

        How the agent should use the file. Null if unset.

      - `mount_path: string`

        Full path of the copied file in the sandbox.

      - `region: string`

        AWS Region of the bucket.

      - `s3_uri: string`

        The S3 object, with `{session_id}` filled in.

      - `updated_at: string`

        When the resource was last updated.

        format: date-time

    - `BetaManagedAgentsSandboxPathResource object`

      A folder or file that the session's sandbox already holds.

      - `type: "sandbox_path"`

      - `id: string`

        Unique identifier of the resource.

        pattern: ^sesrsc_(local_)?01[1-9A-HJ-NP-Za-km-z]{22}$

      - `created_at: string`

        When the resource was created.

        format: date-time

      - `description: string or null`

        What the path holds. Null if unset.

      - `instructions: string or null`

        How the agent should use the path. Null if unset.

      - `is_output: boolean`

        Whether the agent writes finished work here.

      - `path: string`

        Absolute path of the folder or file.

      - `updated_at: string`

        When the resource was last updated.

        format: date-time

  - `stats: BetaManagedAgentsSessionStats`

    Timing statistics for the session.

    - `active_seconds: optional number`

      Cumulative time in seconds the session spent in `running` status. Excludes idle time.

      format: double

    - `duration_seconds: optional number`

      Elapsed time since session creation in seconds. For terminated sessions, frozen at the final update.

      format: double

  - `status: "rescheduling" or "running" or "idle" or "terminated"`

    Current status of the session.

    - `"rescheduling"`

      Transient error occurred, retrying automatically.

    - `"running"`

      Agent is actively executing.

    - `"idle"`

      Agent is waiting for input, including user messages or tool confirmations. Sessions start in idle.

    - `"terminated"`

      Session has ended, either due to an error or completion.

  - `title: string or null`

    Human-readable session title. Null until set.

  - `updated_at: string`

    When the session was last updated.

    format: date-time

  - `usage: BetaManagedAgentsSessionUsage`

    Cumulative token usage for the session.

    - `active_seconds: optional number`

      Cumulative time in seconds during which the session had at least one thread in running status. Overlapping activity from concurrent threads is counted once, unlike `stats.active_seconds`, which sums each thread's own active time. This is the duration the session's runtime cost is priced on.

      format: double

    - `cache_creation: optional BetaManagedAgentsCacheCreationUsage`

      Tokens used to create prompt cache entries, broken down by cache TTL.

      - `ephemeral_1h_input_tokens: optional number`

        Tokens used to create 1-hour ephemeral cache entries.

        format: int64

      - `ephemeral_5m_input_tokens: optional number`

        Tokens used to create 5-minute ephemeral cache entries.

        format: int64

    - `cache_read_input_tokens: optional number`

      Total tokens read from prompt cache.

      format: int64

    - `input_tokens: optional number`

      Total input tokens consumed across all turns.

      format: int64

    - `list_cost: optional BetaMonetaryAmount or null`

      Cumulative list cost of the session across all turns, priced at public list rates. Absent until cost tracking is available for the session.

    - `output_tokens: optional number`

      Total output tokens generated across all turns.

      format: int64

    - `server_tool_use: optional BetaManagedAgentsServerToolUsage or null`

      Cumulative server-executed tool usage across all turns. Absent until server-tool tracking is available for the session.

      - `web_fetch_requests: optional number`

        Number of server-executed web fetch requests.

        format: int32

      - `web_search_requests: optional number`

        Number of server-executed web search requests.

        format: int32

  - `working_directory: string`

    Absolute path in the sandbox where the session's built-in tools start.

  - `execution_identity: optional BetaManagedAgentsBedrockExecutionIdentity or null`

    The IAM role that the session runs as, as an object: `{"type": "aws_role", "role_arn": "<role ARN>"}`. The role is set when the session is created and does not change. It is not the execution role of the sandbox that `environment_id` names. This field is null only for a session that was stored with no role, which no request can create.

    - `BetaManagedAgentsAWSRoleExecutionIdentity object`

      An AWS IAM role principal as returned in API responses.

      - `type: "aws_role"`

      - `role_arn: string`

        The IAM role's ARN.

#### Example

```bash
curl https://bedrock.$AWS_REGION.amazonaws.com/anthropic/v1/sessions/$SESSION_ID \
    -H 'Content-Type: application/json' \
    -H 'anthropic-version: 2026-10-21' \
    -H 'anthropic-beta: managed-agents-2026-04-01' \
    --aws-sigv4 "aws:amz:$AWS_REGION:bedrock" \
    --user "$AWS_ACCESS_KEY_ID:$AWS_SECRET_ACCESS_KEY" \
    -H "x-amz-security-token: $AWS_SESSION_TOKEN" \
    -d '{
          "title": "Claim 2291"
        }'
```

##### Response (200)

```json
{
  "id": "sesn_011CZkZAtmR3yMPDzynEDxu7",
  "agent": {
    "id": "agent_011CZkYpogX7uDKUyvBTophP",
    "description": "A general-purpose starter agent.",
    "mcp_servers": [],
    "model": {
      "id": "us.anthropic.claude-sonnet-5-5",
      "effort": {
        "type": "low"
      },
      "inference_geo": "inference_geo",
      "speed": "standard"
    },
    "multiagent": null,
    "name": "My First Agent",
    "skills": [
      {
        "path": "/opt/company-skills",
        "type": "sandbox_path"
      }
    ],
    "system": "You are a general-purpose agent that can research, write code, run commands, and use connected tools to complete the user's task end to end.",
    "tools": [
      {
        "configs": [],
        "default_config": {
          "enabled": true,
          "permission_policy": {
            "type": "always_ask"
          }
        },
        "type": "agent_toolset_20260401"
      }
    ],
    "type": "agent",
    "version": 1
  },
  "archived_at": null,
  "budget": null,
  "created_at": "2026-03-15T10:00:00Z",
  "created_by": {
    "arn": "arn:aws:iam::111122223333:role/ExampleRole",
    "role_id": "AROAEXAMPLEID",
    "type": "role_actor"
  },
  "environment_id": "arn:aws:bedrock-agentcore:us-east-1:111122223333:runtime/example-sandbox-a1b2c3d4e5",
  "metadata": {
    "foo": "bar"
  },
  "outcome_evaluations": [],
  "resource_arn": null,
  "resources": [
    {
      "id": "sesrsc_011CZkZB2nPq8yVxKdE4wQ1b",
      "created_at": "2026-03-15T10:00:00Z",
      "description": "The finished claim report",
      "instructions": null,
      "is_output": true,
      "mount_as": "read_write",
      "mount_path": "/mnt/outputs",
      "region": "us-east-1",
      "s3_uri": "s3://acme-agents/outputs/sesn_011CZkZAtmR3yMPDzynEDxu7/",
      "type": "s3_mount",
      "updated_at": "2026-03-15T10:00:00Z"
    }
  ],
  "stats": {
    "active_seconds": 0,
    "duration_seconds": 0
  },
  "status": "idle",
  "title": "Claim 2291",
  "type": "session",
  "updated_at": "2026-03-15T10:00:00Z",
  "usage": {
    "active_seconds": 0,
    "cache_creation": {
      "ephemeral_1h_input_tokens": 0,
      "ephemeral_5m_input_tokens": 0
    },
    "cache_read_input_tokens": 0,
    "input_tokens": 0,
    "list_cost": {
      "amount": "2500",
      "currency": "USD"
    },
    "output_tokens": 0,
    "server_tool_use": {
      "web_fetch_requests": 0,
      "web_search_requests": 3
    }
  },
  "working_directory": "/mnt/workspace",
  "execution_identity": {
    "role_arn": "arn:aws:iam::111122223333:role/ExampleRole",
    "type": "aws_role"
  }
}
```

### Delete Session

**DELETE** `/anthropic/v1/sessions/{session_id}`

Delete Session

#### Path parameters

- `session_id: string`

  Unique identifier of the session to delete.

#### Headers

- `"anthropic-version": optional string`

  The version of the Claude API you want to use.

  Read more about versioning and our version history [here](https://platform.claude.com/docs/en/api/versioning?sdk=http).

- `"anthropic-beta": optional array of AnthropicBeta`

  This endpoint is in beta: requests must send `managed-agents-2026-04-01` in this header.

  - `string`

  - `"computer-use-2024-10-22"`

  - `"computer-use-2025-01-24"`

  - `"output-128k-2025-02-19"`

  - `"mcp-client-2025-04-04"`

  - `"mcp-client-2025-11-20"`

  - `"dev-full-thinking-2025-05-14"`

  - `"interleaved-thinking-2025-05-14"`

  - `"code-execution-2025-05-22"`

  - `"context-1m-2025-08-07"`

  - `"context-management-2025-06-27"`

  - `"model-context-window-exceeded-2025-08-26"`

  - `"fast-mode-2026-02-01"`

  - `"output-300k-2026-03-24"`

  - `"user-profiles-2026-03-24"`

  - `"user-profiles-2026-08-18"`

  - `"user-profiles-2026-09-04"`

  - `"advisor-tool-2026-03-01"`

  - `"managed-agents-2026-04-01"`

  - `"dreaming-2026-04-21"`

  - `"thinking-token-count-2026-05-13"`

  - `"server-side-fallback-2026-06-01"`

  - `"server-side-fallback-2026-07-01"`

  - `"fallback-credit-2026-06-01"`

  - `"fallback-credit-2026-07-01"`

  - `"agent-memory-2026-07-22"`

  - `"mid-conversation-tool-changes-2026-07-01"`

  - `"compact-2026-01-12"`

  - `"computer-use-2025-11-24"`

  - `"mcp-tunnels-2026-06-22"`

  - `"structured-outputs-2025-11-13"`

  - `"task-budgets-2026-03-13"`

  - `"thinking-display-updates-2026-08-18"`

  - `"mid-conversation-output-config-2026-07-01"`

  - `"thinking-binding-controls-2026-08-01"`

  - `"mid-conversation-system-clear-at-2026-08-21"`

  - `"compact-2026-09-04"`

  - `"inline-tools-2026-09-15"`

  - `"mcp-client-2026-09-15"`

  - `"ce-plugins-2026-09-01"`

  - `"spend-limit-reads-2026-09-26"`

  - `"telemetry-destinations-2026-08-11"`

  - `"webhooks-2026-10-07"`

  - `"admin-user-sign-out-2026-10-08"`

  - `"message-threads-2026-08-12"`

  - `"analytics-usage-cost-2026-08-24"`

  - `"experimental-claude-tag-2026-10-21"`

  - `"admin-ip-allowlist-2026-10-22"`

  - `"ce-claude-code-managed-settings-2026-10-06"`

  - `"ce-connectors-2026-09-16"`

  - `"ce-project-tags-2026-10-09"`

  - `"efs-2026-10-01"`

  - `"google-managed-data-controls-2026-09-01"`

  - `"mcp-client-2026-11-21"`

  - `"platform-efs-attestation-2026-11-05"`

  - `"resumption-2026-10-08"`

  - `"thinking-display-titles-2026-12-01"`

  - `"user-profiles-billing-2026-10-01"`

#### Returns

- `BetaManagedAgentsDeletedSession object`

  Confirmation that a `session` has been permanently deleted.

  - `type: "session_deleted"`

  - `session_id: string`

    ID of the deleted session.

  - `id: string`

    **Deprecated**: Use `session_id` instead.

#### Example

```bash
curl https://bedrock.$AWS_REGION.amazonaws.com/anthropic/v1/sessions/$SESSION_ID \
    -X DELETE \
    -H 'anthropic-version: 2026-10-21' \
    -H 'anthropic-beta: managed-agents-2026-04-01' \
    --aws-sigv4 "aws:amz:$AWS_REGION:bedrock" \
    --user "$AWS_ACCESS_KEY_ID:$AWS_SECRET_ACCESS_KEY" \
    -H "x-amz-security-token: $AWS_SESSION_TOKEN"
```

##### Response (200)

```json
{
  "id": "sesn_011CZkZAtmR3yMPDzynEDxu7",
  "session_id": "sesn_011CZkZAtmR3yMPDzynEDxu7",
  "type": "session_deleted"
}
```

### Archive Session

**POST** `/anthropic/v1/sessions/{session_id}/archive`

Archive Session

#### Path parameters

- `session_id: string`

  Unique identifier of the session to archive.

#### Headers

- `"anthropic-version": optional string`

  The version of the Claude API you want to use.

  Read more about versioning and our version history [here](https://platform.claude.com/docs/en/api/versioning?sdk=http).

- `"anthropic-beta": optional array of AnthropicBeta`

  This endpoint is in beta: requests must send `managed-agents-2026-04-01` in this header.

  - `string`

  - `"computer-use-2024-10-22"`

  - `"computer-use-2025-01-24"`

  - `"output-128k-2025-02-19"`

  - `"mcp-client-2025-04-04"`

  - `"mcp-client-2025-11-20"`

  - `"dev-full-thinking-2025-05-14"`

  - `"interleaved-thinking-2025-05-14"`

  - `"code-execution-2025-05-22"`

  - `"context-1m-2025-08-07"`

  - `"context-management-2025-06-27"`

  - `"model-context-window-exceeded-2025-08-26"`

  - `"fast-mode-2026-02-01"`

  - `"output-300k-2026-03-24"`

  - `"user-profiles-2026-03-24"`

  - `"user-profiles-2026-08-18"`

  - `"user-profiles-2026-09-04"`

  - `"advisor-tool-2026-03-01"`

  - `"managed-agents-2026-04-01"`

  - `"dreaming-2026-04-21"`

  - `"thinking-token-count-2026-05-13"`

  - `"server-side-fallback-2026-06-01"`

  - `"server-side-fallback-2026-07-01"`

  - `"fallback-credit-2026-06-01"`

  - `"fallback-credit-2026-07-01"`

  - `"agent-memory-2026-07-22"`

  - `"mid-conversation-tool-changes-2026-07-01"`

  - `"compact-2026-01-12"`

  - `"computer-use-2025-11-24"`

  - `"mcp-tunnels-2026-06-22"`

  - `"structured-outputs-2025-11-13"`

  - `"task-budgets-2026-03-13"`

  - `"thinking-display-updates-2026-08-18"`

  - `"mid-conversation-output-config-2026-07-01"`

  - `"thinking-binding-controls-2026-08-01"`

  - `"mid-conversation-system-clear-at-2026-08-21"`

  - `"compact-2026-09-04"`

  - `"inline-tools-2026-09-15"`

  - `"mcp-client-2026-09-15"`

  - `"ce-plugins-2026-09-01"`

  - `"spend-limit-reads-2026-09-26"`

  - `"telemetry-destinations-2026-08-11"`

  - `"webhooks-2026-10-07"`

  - `"admin-user-sign-out-2026-10-08"`

  - `"message-threads-2026-08-12"`

  - `"analytics-usage-cost-2026-08-24"`

  - `"experimental-claude-tag-2026-10-21"`

  - `"admin-ip-allowlist-2026-10-22"`

  - `"ce-claude-code-managed-settings-2026-10-06"`

  - `"ce-connectors-2026-09-16"`

  - `"ce-project-tags-2026-10-09"`

  - `"efs-2026-10-01"`

  - `"google-managed-data-controls-2026-09-01"`

  - `"mcp-client-2026-11-21"`

  - `"platform-efs-attestation-2026-11-05"`

  - `"resumption-2026-10-08"`

  - `"thinking-display-titles-2026-12-01"`

  - `"user-profiles-billing-2026-10-01"`

#### Returns

- `BetaManagedAgentsBedrockSession object`

  A Managed Agents `session` on Amazon Bedrock.

  - `type: "session"`

  - `id: string`

    Unique identifier of the session.

    maxLength: 64, pattern: ^sesn_(local_)?01[1-9A-HJ-NP-Za-km-z]{22,}$

  - `agent: BetaManagedAgentsBedrockSessionAgent`

    The session's copy of its agent.

    - `type: "agent"`

    - `id: string`

      Unique identifier of the agent.

    - `description: string or null`

      Description of what the agent does. Null if unset.

    - `mcp_servers: array of BetaManagedAgentsGatewayMCPServer`

      MCP servers the agent connects to.

      - `BetaManagedAgentsAWSAgentCoreGatewayMCPServer object`

        MCP server connection through an Amazon Bedrock AgentCore gateway as returned in API responses.

        - `type: "aws_agentcore_gateway"`

        - `gateway_arn: string`

          ARN of the gateway.

        - `name: string`

          Unique name of this server, referenced by mcp_toolset configurations.

    - `model: BetaManagedAgentsModelConfig`

      Model the agent uses.

      - `id: BetaManagedAgentsModel`

        The model that will power your agent.

        See [models](https://docs.anthropic.com/en/docs/models-overview) for additional details and options.

        - `"claude-opus-5-6"`

          Powerful intelligence for coding, knowledge work, and long-running agents

        - `"claude-sonnet-5-6"`

          Efficient model for coding and agents

        - `"claude-fable-5-2"`

          Built for the most ambitious work in coding, enterprise workflows, and the sciences

        - `"claude-haiku-5-5"`

          Fastest model for high-volume, real-time tasks

        - `"claude-sonnet-5-5"`

          Efficient model for coding and agents

        - `"claude-opus-5-5"`

          Powerful intelligence for coding, knowledge work, and long-running agents

        - `"claude-fable-5-1"`

          Frontier intelligence for ambitious tasks across coding, scientific discovery, and enterprise workflows

        - `"claude-sonnet-5"`

          Efficient model for coding and agents

        - `"claude-fable-5"`

          Next generation of intelligence for the hardest knowledge work and coding problems

        - `"claude-opus-5"`

          Powerful intelligence for long-running agents and coding

        - `"claude-opus-4-8"`

          Powerful intelligence for long-running agents and coding

        - `"claude-opus-4-7"`

          Powerful intelligence for long-running agents and coding

        - `"claude-opus-4-6"`

          Powerful intelligence for long-running agents and coding

        - `"claude-sonnet-4-6"`

          Best combination of speed and intelligence

        - `"claude-haiku-4-5"`

        - `"claude-haiku-4-5-20251001"`

        - `"claude-opus-4-5"`

          **Deprecated**: Will reach end-of-life on January 22, 2027. Please migrate to claude-opus-5-5. Visit https://docs.anthropic.com/en/docs/resources/model-deprecations for more information.

          Powerful intelligence for long-running agents and coding

        - `"claude-opus-4-5-20251101"`

          **Deprecated**: Will reach end-of-life on January 22, 2027. Please migrate to claude-opus-5-5. Visit https://docs.anthropic.com/en/docs/resources/model-deprecations for more information.

          Powerful intelligence for long-running agents and coding

        - `string`

      - `effort: optional BetaManagedAgentsEffortLow or BetaManagedAgentsEffortMedium or BetaManagedAgentsEffortHigh or 2 more`

        How hard Claude works on each inference call. One of `low`, `medium`, `high`, `xhigh`, `max`. Always present; resolved to the per-model default at save time when not supplied.

        - `BetaManagedAgentsEffortLow object`

          Low effort. Favors latency over reasoning depth.

          - `type: "low"`

        - `BetaManagedAgentsEffortMedium object`

          Medium effort. Balances latency and reasoning depth.

          - `type: "medium"`

        - `BetaManagedAgentsEffortHigh object`

          High effort. Favors reasoning depth.

          - `type: "high"`

        - `BetaManagedAgentsEffortXHigh object`

          Extra-high effort. Not all models accept this level.

          - `type: "xhigh"`

        - `BetaManagedAgentsEffortMax object`

          Maximum effort. Favors reasoning depth over latency.

          - `type: "max"`

      - `inference_geo: optional string`

        Geographic region for model inference. When unset, requests fall through to the workspace's default_inference_geo.

      - `speed: optional "standard" or "fast"`

        Inference speed mode. `fast` provides significantly faster output token generation at premium pricing. Defaults to `standard`. Not all models support `fast`; invalid combinations are rejected at create time.

        - `"standard"`

        - `"fast"`

    - `multiagent: BetaManagedAgentsBedrockSessionMultiagent or null`

      Resolved multiagent orchestration configuration. Null when the agent is single-threaded.

      - `BetaManagedAgentsBedrockSessionMultiagentCoordinator object`

        Resolved coordinator topology with full agent definitions for each roster member.

        - `type: "coordinator"`

        - `agents: array of BetaManagedAgentsBedrockSessionRosterEntry`

          Full `agent` definitions the coordinator may spawn as session threads.

          - `BetaManagedAgentsBedrockSessionThreadAgent object`

            Resolved `agent` definition for a single `session_thread` on Amazon Bedrock. Snapshot of the agent at thread creation time. The multiagent roster is not repeated here; read it from the session's `agent`.

            - `type: "agent"`

            - `id: string`

              Unique identifier of the agent.

            - `description: string or null`

              Description of what the agent does. Null if unset.

            - `mcp_servers: array of BetaManagedAgentsGatewayMCPServer`

              MCP servers the agent connects to.

              - `BetaManagedAgentsAWSAgentCoreGatewayMCPServer object`

                MCP server connection through an Amazon Bedrock AgentCore gateway as returned in API responses.

            - `model: BetaManagedAgentsModelConfig`

              Model the agent uses.

            - `name: string`

              Human-readable name of the agent.

            - `skills: array of BetaManagedAgentsSandboxSkill`

              Folders of skills available to the agent, with `{session_id}` filled in.

              - `BetaManagedAgentsSandboxPathSkill object`

                A folder in the session's sandbox that contains skills, as returned in API responses.

                - `type: "sandbox_path"`

                - `path: string`

                  Absolute path of the folder.

              - `BetaManagedAgentsS3MountSkill object`

                An S3 folder that contains skills, as returned in API responses.

                - `type: "s3_mount"`

                - `mount_path: string`

                  Where the folder is mounted in the sandbox.

                - `region: string`

                  AWS Region of the bucket.

                - `s3_uri: string`

                  The S3 folder, with exactly one trailing `/`. `{session_id}` is returned as written.

            - `system: string or null`

              System prompt. Null if unset.

            - `tools: array of BetaManagedAgentsBedrockAgentTool`

              Tool configurations available to the agent.

              - `BetaManagedAgentsAgentToolset20260401 object`

                - `type: "agent_toolset_20260401"`

                - `configs: array of BetaManagedAgentsAgentToolConfig`

                  - `BetaManagedAgentsBashToolConfig object`

                    Configuration for the bash tool.

                    - `type: "bash"`

                    - `enabled: boolean`

                    - `name: "bash"`

                    - `permission_policy: BetaManagedAgentsAlwaysAllowPolicy or BetaManagedAgentsAlwaysAskPolicy or BetaManagedAgentsAutoPolicy`

                      Permission policy for tool execution.

                      - `BetaManagedAgentsAlwaysAllowPolicy object`

                        Tool calls are automatically approved without user confirmation.

                        - `type: "always_allow"`

                      - `BetaManagedAgentsAlwaysAskPolicy object`

                        Tool calls require user confirmation before execution.

                        - `type: "always_ask"`

                      - `BetaManagedAgentsAutoPolicy object`

                        The server decides each tool call individually: it judges, from the tool, its input, and the session content so far, whether the call is safe to execute or high-risk, and evaluates it to allow when judged safe and to deny when judged high-risk. A call the server cannot reach a judgement on evaluates to ask, or for some causes to deny, for example when the organization is out of credits or has reached a spend limit.

                        - `type: "auto"`

                  - `BetaManagedAgentsEditToolConfig object`

                    Configuration for the edit tool.

                    - `type: "edit"`

                    - `enabled: boolean`

                    - `name: "edit"`

                    - `permission_policy: BetaManagedAgentsAlwaysAllowPolicy or BetaManagedAgentsAlwaysAskPolicy or BetaManagedAgentsAutoPolicy`

                      Permission policy for tool execution.

                      - `BetaManagedAgentsAlwaysAllowPolicy object`

                        Tool calls are automatically approved without user confirmation.

                      - `BetaManagedAgentsAlwaysAskPolicy object`

                        Tool calls require user confirmation before execution.

                      - `BetaManagedAgentsAutoPolicy object`

                        The server decides each tool call individually: it judges, from the tool, its input, and the session content so far, whether the call is safe to execute or high-risk, and evaluates it to allow when judged safe and to deny when judged high-risk. A call the server cannot reach a judgement on evaluates to ask, or for some causes to deny, for example when the organization is out of credits or has reached a spend limit.

                  - `BetaManagedAgentsReadToolConfig object`

                    Configuration for the read tool.

                    - `type: "read"`

                    - `enabled: boolean`

                    - `name: "read"`

                    - `permission_policy: BetaManagedAgentsAlwaysAllowPolicy or BetaManagedAgentsAlwaysAskPolicy or BetaManagedAgentsAutoPolicy`

                      Permission policy for tool execution.

                      - `BetaManagedAgentsAlwaysAllowPolicy object`

                        Tool calls are automatically approved without user confirmation.

                      - `BetaManagedAgentsAlwaysAskPolicy object`

                        Tool calls require user confirmation before execution.

                      - `BetaManagedAgentsAutoPolicy object`

                        The server decides each tool call individually: it judges, from the tool, its input, and the session content so far, whether the call is safe to execute or high-risk, and evaluates it to allow when judged safe and to deny when judged high-risk. A call the server cannot reach a judgement on evaluates to ask, or for some causes to deny, for example when the organization is out of credits or has reached a spend limit.

                  - `BetaManagedAgentsWriteToolConfig object`

                    Configuration for the write tool.

                    - `type: "write"`

                    - `enabled: boolean`

                    - `name: "write"`

                    - `permission_policy: BetaManagedAgentsAlwaysAllowPolicy or BetaManagedAgentsAlwaysAskPolicy or BetaManagedAgentsAutoPolicy`

                      Permission policy for tool execution.

                      - `BetaManagedAgentsAlwaysAllowPolicy object`

                        Tool calls are automatically approved without user confirmation.

                      - `BetaManagedAgentsAlwaysAskPolicy object`

                        Tool calls require user confirmation before execution.

                      - `BetaManagedAgentsAutoPolicy object`

                        The server decides each tool call individually: it judges, from the tool, its input, and the session content so far, whether the call is safe to execute or high-risk, and evaluates it to allow when judged safe and to deny when judged high-risk. A call the server cannot reach a judgement on evaluates to ask, or for some causes to deny, for example when the organization is out of credits or has reached a spend limit.

                  - `BetaManagedAgentsGlobToolConfig object`

                    Configuration for the glob tool.

                    - `type: "glob"`

                    - `enabled: boolean`

                    - `name: "glob"`

                    - `permission_policy: BetaManagedAgentsAlwaysAllowPolicy or BetaManagedAgentsAlwaysAskPolicy or BetaManagedAgentsAutoPolicy`

                      Permission policy for tool execution.

                      - `BetaManagedAgentsAlwaysAllowPolicy object`

                        Tool calls are automatically approved without user confirmation.

                      - `BetaManagedAgentsAlwaysAskPolicy object`

                        Tool calls require user confirmation before execution.

                      - `BetaManagedAgentsAutoPolicy object`

                        The server decides each tool call individually: it judges, from the tool, its input, and the session content so far, whether the call is safe to execute or high-risk, and evaluates it to allow when judged safe and to deny when judged high-risk. A call the server cannot reach a judgement on evaluates to ask, or for some causes to deny, for example when the organization is out of credits or has reached a spend limit.

                  - `BetaManagedAgentsGrepToolConfig object`

                    Configuration for the grep tool.

                    - `type: "grep"`

                    - `enabled: boolean`

                    - `name: "grep"`

                    - `permission_policy: BetaManagedAgentsAlwaysAllowPolicy or BetaManagedAgentsAlwaysAskPolicy or BetaManagedAgentsAutoPolicy`

                      Permission policy for tool execution.

                      - `BetaManagedAgentsAlwaysAllowPolicy object`

                        Tool calls are automatically approved without user confirmation.

                      - `BetaManagedAgentsAlwaysAskPolicy object`

                        Tool calls require user confirmation before execution.

                      - `BetaManagedAgentsAutoPolicy object`

                        The server decides each tool call individually: it judges, from the tool, its input, and the session content so far, whether the call is safe to execute or high-risk, and evaluates it to allow when judged safe and to deny when judged high-risk. A call the server cannot reach a judgement on evaluates to ask, or for some causes to deny, for example when the organization is out of credits or has reached a spend limit.

                  - `BetaManagedAgentsWebFetchToolConfig object`

                    Configuration for the web_fetch tool.

                    - `type: "web_fetch"`

                    - `enabled: boolean`

                    - `name: "web_fetch"`

                    - `permission_policy: BetaManagedAgentsAlwaysAllowPolicy or BetaManagedAgentsAlwaysAskPolicy or BetaManagedAgentsAutoPolicy`

                      Permission policy for tool execution.

                      - `BetaManagedAgentsAlwaysAllowPolicy object`

                        Tool calls are automatically approved without user confirmation.

                      - `BetaManagedAgentsAlwaysAskPolicy object`

                        Tool calls require user confirmation before execution.

                      - `BetaManagedAgentsAutoPolicy object`

                        The server decides each tool call individually: it judges, from the tool, its input, and the session content so far, whether the call is safe to execute or high-risk, and evaluates it to allow when judged safe and to deny when judged high-risk. A call the server cannot reach a judgement on evaluates to ask, or for some causes to deny, for example when the organization is out of credits or has reached a spend limit.

                    - `url_sources: BetaManagedAgentsWebFetchURLSources or null`

                      Which sources contribute URLs the tool may fetch, always in the object form. Null when not set, which allows every source.

                      - `client_tool_results: BetaManagedAgentsWebFetchURLSourceToolFilter or null`

                        Which custom tools' results contribute URLs that may be fetched. Null when not set, which allows every custom tool's results.

                        - `BetaManagedAgentsWebFetchURLSourceAll object`

                          Every URL from this source may be fetched. This is the default.

                          - `type: "all"`

                        - `BetaManagedAgentsWebFetchURLSourceNone object`

                          This source contributes no URLs that may be fetched.

                          - `type: "none"`

                        - `BetaManagedAgentsWebFetchURLSourceOnly object`

                          Only the named tools' results contribute URLs that may be fetched.

                          - `type: "only"`

                          - `tools: array of BetaManagedAgentsWebFetchURLSourceToolReference`

                            The tools whose results contribute. Between 1 and 128 entries, each with a different name. An empty list is rejected; use "none" to allow no tool's results.

                            - `type: "tool_reference"`

                              Must be "tool_reference".

                            - `name: string`

                              Name of the tool. Compared exactly, so upper and lower case letters are different.

                              minLength: 1, maxLength: 128

                        - `BetaManagedAgentsWebFetchURLSourceExcept object`

                          Every tool's results contribute URLs that may be fetched, except the named tools' results.

                          - `type: "except"`

                          - `tools: array of BetaManagedAgentsWebFetchURLSourceToolReference`

                            The tools whose results do not contribute. Between 1 and 128 entries, each with a different name. An empty list is rejected; use "all" to leave out no tool's results.

                            - `type: "tool_reference"`

                              Must be "tool_reference".

                            - `name: string`

                              Name of the tool. Compared exactly, so upper and lower case letters are different.

                              minLength: 1, maxLength: 128

                      - `server_tool_results: BetaManagedAgentsWebFetchURLSourceToolFilter or null`

                        Which of the web_search and web_fetch tools' results contribute URLs that may be fetched. Null when not set, which allows both.

                      - `user_input: BetaManagedAgentsWebFetchURLSourceUserInput or null`

                        Whether URLs in the text of user messages may be fetched. Null when not set, which allows them.

                        - `BetaManagedAgentsWebFetchURLSourceAll object`

                          Every URL from this source may be fetched. This is the default.

                        - `BetaManagedAgentsWebFetchURLSourceNone object`

                          This source contributes no URLs that may be fetched.

                    - `allowed_domains: optional array of string`

                    - `blocked_domains: optional array of string`

                    - `max_content_tokens: optional number or null`

                      format: int32

                  - `BetaManagedAgentsWebSearchToolConfig object`

                    Configuration for the web_search tool.

                    - `type: "web_search"`

                    - `enabled: boolean`

                    - `name: "web_search"`

                    - `permission_policy: BetaManagedAgentsAlwaysAllowPolicy or BetaManagedAgentsAlwaysAskPolicy or BetaManagedAgentsAutoPolicy`

                      Permission policy for tool execution.

                      - `BetaManagedAgentsAlwaysAllowPolicy object`

                        Tool calls are automatically approved without user confirmation.

                      - `BetaManagedAgentsAlwaysAskPolicy object`

                        Tool calls require user confirmation before execution.

                      - `BetaManagedAgentsAutoPolicy object`

                        The server decides each tool call individually: it judges, from the tool, its input, and the session content so far, whether the call is safe to execute or high-risk, and evaluates it to allow when judged safe and to deny when judged high-risk. A call the server cannot reach a judgement on evaluates to ask, or for some causes to deny, for example when the organization is out of credits or has reached a spend limit.

                    - `allowed_domains: optional array of string`

                    - `blocked_domains: optional array of string`

                    - `user_location: optional BetaManagedAgentsUserLocation or null`

                      Approximate user location for search result localization.

                      - `type: "approximate"`

                        Location precision. Only "approximate" is supported.

                      - `city: optional string or null`

                        City name.

                        minLength: 1, maxLength: 255

                      - `country: optional string or null`

                        Two-letter ISO 3166-1 country code, uppercase.

                        pattern: ^[A-Z]{2}$

                      - `region: optional string or null`

                        Region or state name.

                        minLength: 1, maxLength: 255

                      - `timezone: optional string or null`

                        IANA timezone identifier, e.g. "America/Los_Angeles".

                        minLength: 1, maxLength: 255

                - `default_config: BetaManagedAgentsAgentToolsetDefaultConfig`

                  Resolved default configuration for agent tools.

                  - `enabled: boolean`

                  - `permission_policy: BetaManagedAgentsAlwaysAllowPolicy or BetaManagedAgentsAlwaysAskPolicy or BetaManagedAgentsAutoPolicy`

                    Permission policy for tool execution.

                    - `BetaManagedAgentsAlwaysAllowPolicy object`

                      Tool calls are automatically approved without user confirmation.

                    - `BetaManagedAgentsAlwaysAskPolicy object`

                      Tool calls require user confirmation before execution.

                    - `BetaManagedAgentsAutoPolicy object`

                      The server decides each tool call individually: it judges, from the tool, its input, and the session content so far, whether the call is safe to execute or high-risk, and evaluates it to allow when judged safe and to deny when judged high-risk. A call the server cannot reach a judgement on evaluates to ask, or for some causes to deny, for example when the organization is out of credits or has reached a spend limit.

              - `BetaManagedAgentsMCPToolset object`

                - `type: "mcp_toolset"`

                - `configs: array of BetaManagedAgentsMCPToolConfig`

                  - `enabled: boolean`

                  - `name: string`

                  - `permission_policy: BetaManagedAgentsAlwaysAllowPolicy or BetaManagedAgentsAlwaysAskPolicy or BetaManagedAgentsAutoPolicy`

                    Permission policy for tool execution.

                    - `BetaManagedAgentsAlwaysAllowPolicy object`

                      Tool calls are automatically approved without user confirmation.

                    - `BetaManagedAgentsAlwaysAskPolicy object`

                      Tool calls require user confirmation before execution.

                    - `BetaManagedAgentsAutoPolicy object`

                      The server decides each tool call individually: it judges, from the tool, its input, and the session content so far, whether the call is safe to execute or high-risk, and evaluates it to allow when judged safe and to deny when judged high-risk. A call the server cannot reach a judgement on evaluates to ask, or for some causes to deny, for example when the organization is out of credits or has reached a spend limit.

                - `default_config: BetaManagedAgentsMCPToolsetDefaultConfig`

                  Resolved default configuration for all tools from an MCP server.

                  - `enabled: boolean`

                  - `permission_policy: BetaManagedAgentsAlwaysAllowPolicy or BetaManagedAgentsAlwaysAskPolicy or BetaManagedAgentsAutoPolicy`

                    Permission policy for tool execution.

                    - `BetaManagedAgentsAlwaysAllowPolicy object`

                      Tool calls are automatically approved without user confirmation.

                    - `BetaManagedAgentsAlwaysAskPolicy object`

                      Tool calls require user confirmation before execution.

                    - `BetaManagedAgentsAutoPolicy object`

                      The server decides each tool call individually: it judges, from the tool, its input, and the session content so far, whether the call is safe to execute or high-risk, and evaluates it to allow when judged safe and to deny when judged high-risk. A call the server cannot reach a judgement on evaluates to ask, or for some causes to deny, for example when the organization is out of credits or has reached a spend limit.

                - `mcp_server_name: string`

              - `BetaManagedAgentsCustomTool object`

                A custom tool as returned in API responses.

                - `type: "custom"`

                - `description: string`

                - `input_schema: BetaManagedAgentsCustomToolInputSchema`

                  JSON Schema for custom tool input parameters.

                  - `type: "object"`

                  - `properties: optional map[unknown] or null`

                  - `required: optional array of string or null`

                - `name: string`

                - `permission_policy: optional BetaManagedAgentsAlwaysAllowPolicy or BetaManagedAgentsAlwaysAskPolicy or BetaManagedAgentsAutoPolicy`

                  Permission policy for this tool. Can be absent when none was set, which means always_allow.

                  - `BetaManagedAgentsAlwaysAllowPolicy object`

                    Tool calls are automatically approved without user confirmation.

                  - `BetaManagedAgentsAlwaysAskPolicy object`

                    Tool calls require user confirmation before execution.

                  - `BetaManagedAgentsAutoPolicy object`

                    The server decides each tool call individually: it judges, from the tool, its input, and the session content so far, whether the call is safe to execute or high-risk, and evaluates it to allow when judged safe and to deny when judged high-risk. A call the server cannot reach a judgement on evaluates to ask, or for some causes to deny, for example when the organization is out of credits or has reached a spend limit.

              - `BetaManagedAgentsMemoryToolset20261030 object`

                The memory toolset of an agent, with every default filled in.

                - `type: "memory_toolset_20261030"`

                - `configs: array of BetaManagedAgentsMemoryToolConfig`

                  The entries the request sent, in its order. Empty if it sent none.

                  - `type: BetaManagedAgentsMemoryToolName`

                    The same value as `name`.

                    - `"memory_list"`

                    - `"memory_read"`

                    - `"memory_search"`

                    - `"memory_write"`

                    - `"memory_str_replace"`

                    - `"memory_append"`

                    - `"memory_delete"`

                  - `enabled: boolean`

                  - `name: BetaManagedAgentsMemoryToolName`

                    Memory tool identifier. `memory_list`, `memory_read` and `memory_search` read. `memory_write`, `memory_str_replace`, `memory_append` and `memory_delete` write.

                  - `permission_policy: BetaManagedAgentsAlwaysAllowPolicy or BetaManagedAgentsAlwaysAskPolicy or BetaManagedAgentsAutoPolicy`

                    Permission policy for tool execution.

                    - `BetaManagedAgentsAlwaysAllowPolicy object`

                      Tool calls are automatically approved without user confirmation.

                    - `BetaManagedAgentsAlwaysAskPolicy object`

                      Tool calls require user confirmation before execution.

                    - `BetaManagedAgentsAutoPolicy object`

                      The server decides each tool call individually: it judges, from the tool, its input, and the session content so far, whether the call is safe to execute or high-risk, and evaluates it to allow when judged safe and to deny when judged high-risk. A call the server cannot reach a judgement on evaluates to ask, or for some causes to deny, for example when the organization is out of credits or has reached a spend limit.

                - `default_config: BetaManagedAgentsAgentToolsetDefaultConfig`

                  Resolved default configuration for agent tools.

            - `version: number`

              Version of the agent the snapshot was taken from.

              format: int32

    - `name: string`

      Human-readable name of the agent.

    - `skills: array of BetaManagedAgentsSandboxSkill`

      Folders of skills available to the agent, with `{session_id}` filled in.

      - `BetaManagedAgentsSandboxPathSkill object`

        A folder in the session's sandbox that contains skills, as returned in API responses.

      - `BetaManagedAgentsS3MountSkill object`

        An S3 folder that contains skills, as returned in API responses.

    - `system: string or null`

      System prompt. Null if unset.

    - `tools: array of BetaManagedAgentsBedrockAgentTool`

      Tool configurations available to the agent.

      - `BetaManagedAgentsAgentToolset20260401 object`

      - `BetaManagedAgentsMCPToolset object`

      - `BetaManagedAgentsCustomTool object`

        A custom tool as returned in API responses.

      - `BetaManagedAgentsMemoryToolset20261030 object`

        The memory toolset of an agent, with every default filled in.

    - `version: number`

      Version of the agent the session was created from.

      format: int32

  - `archived_at: string or null`

    When the session was archived. Null if not archived.

    format: date-time

  - `budget: BetaManagedAgentsBudgetLimit or null`

    The session's enforced spend ceiling, or null when no budget is set. The field can also be absent: read that as no budget.

    - `type: "limit"`

    - `max_list_cost: BetaMonetaryAmount`

      Maximum list cost the session may accrue. List price is used regardless of any negotiated discount, so the cap fires at or before the actual charge.

      - `amount: string`

        Amount in minor units of the currency, as an integer decimal string with no leading zeros: "2500" is $25.00 and "50" is fifty cents. A string rather than a number so no float rounding is ever applied.

        maxLength: 19, pattern: ^(0|[1-9]\d*)$

      - `currency: BetaCurrency`

        Uppercase ISO-4217 currency code. `USD` is the only currency currently supported; the accepted set is closed and grows only when a new currency is priced.

  - `created_at: string`

    When the session was created.

    format: date-time

  - `created_by: BetaManagedAgentsCallerIdentity or null`

    The caller that created the session. Null when no creator was recorded.

    - `BetaManagedAgentsPersonActor object`

      A person who signed in through an identity provider.

      - `type: "person_actor"`

      - `issuer: string`

        The person's identity provider.

        maxLength: 512

      - `subject: string`

        The person's subject at that identity provider.

        maxLength: 1024

    - `BetaManagedAgentsRoleActor object`

      An IAM role.

      - `type: "role_actor"`

      - `arn: string`

        The IAM role's ARN.

        maxLength: 768

      - `role_id: string`

        The IAM role's unique ID.

        maxLength: 128

    - `BetaManagedAgentsIAMUserActor object`

      An IAM user.

      - `type: "iam_user_actor"`

      - `arn: string`

        The IAM user's ARN at the time of the request. Renaming the user changes its ARN and not its ID.

        maxLength: 768

      - `iam_user_id: string`

        The IAM user's unique ID.

        maxLength: 128

    - `BetaManagedAgentsRootUserActor object`

      The root user of an AWS account.

      - `type: "root_user_actor"`

      - `arn: string`

        The root user's ARN.

        maxLength: 768

  - `environment_id: string`

    ARN of the sandbox where the session's built-in tools run.

  - `metadata: map[string]`

    Arbitrary key-value metadata.

  - `outcome_evaluations: array of BetaManagedAgentsOutcomeEvaluationResource`

    Per-outcome evaluation state. Amazon Bedrock does not support outcomes, so the list is empty unless the session already holds one.

    - `type: "outcome_evaluation"`

    - `completed_at: string or null`

      When the outcome reached a terminal result. Null while `pending`/`running`/`evaluating`.

      format: date-time

    - `description: string`

      What the agent should produce.

    - `explanation: string or null`

      Grader's verdict text from the most recent evaluation. For `satisfied`, explains why criteria are met; for `needs_revision` (intermediate), what's missing; for `failed`, why unrecoverable.

    - `iteration: number`

      0-indexed revision cycle the outcome is currently on.

      format: int32

    - `outcome_id: string`

      Server-generated outc_ ID for this outcome.

    - `result: string`

      Current evaluation state. `pending` before the agent begins work; `running` while producing or revising; `evaluating` while the grader scores; `satisfied`/`max_iterations_reached`/`failed`/`interrupted` are terminal.

  - `resource_arn: string or null`

    ARN of the session itself, not of an IAM role. It never changes. Null for a session that was created without one.

    maxLength: 512

  - `resources: array of BetaManagedAgentsBedrockSessionResource`

    Resources of the session's sandbox. They cannot be changed after the session is created.

    - `BetaManagedAgentsBedrockMemoryStoreResource object`

      A memory store attached to an agent session on Amazon Bedrock. `name` and `description` are copied from the memory store when the session is created.

      - `type: "memory_store"`

      - `id: string`

        Unique identifier of the resource.

        pattern: ^sesrsc_(local_)?01[1-9A-HJ-NP-Za-km-z]{22}$

      - `access: "read_write" or "read_only"`

        Access mode for the store. `read_write` if the request didn't set it.

        - `"read_write"`

        - `"read_only"`

      - `created_at: string`

        When the resource was created.

        format: date-time

      - `description: string`

        Description of the memory store when the session was created. Empty string when the store has none.

      - `instructions: string or null`

        Per-attachment guidance for the agent on how to use this store. Null if unset.

      - `memory_store_id: string`

        ID of the attached memory store (`memstore_...`).

      - `name: string`

        Display name of the memory store when the session was created.

      - `updated_at: string`

        When the resource was last updated.

        format: date-time

    - `BetaManagedAgentsS3MountResource object`

      An S3 folder mounted into the session's sandbox.

      - `type: "s3_mount"`

      - `id: string`

        Unique identifier of the resource.

        pattern: ^sesrsc_(local_)?01[1-9A-HJ-NP-Za-km-z]{22}$

      - `created_at: string`

        When the resource was created.

        format: date-time

      - `description: string or null`

        What the folder holds. Null if unset.

      - `instructions: string or null`

        How the agent should use the folder. Null if unset.

      - `is_output: boolean`

        Whether the agent writes finished work here.

      - `mount_as: "read_write" or "read_only"`

        The mode the folder is mounted in each time the sandbox starts, as set when the session was created. It does not report the folder's current mode.

        - `"read_write"`

        - `"read_only"`

      - `mount_path: string`

        Where the folder is mounted in the sandbox.

      - `region: string`

        AWS Region of the bucket.

      - `s3_uri: string`

        The S3 folder, with `{session_id}` filled in and exactly one trailing `/`.

      - `updated_at: string`

        When the resource was last updated.

        format: date-time

    - `BetaManagedAgentsS3ObjectResource object`

      One S3 object copied into the session's sandbox.

      - `type: "s3_object"`

      - `id: string`

        Unique identifier of the resource.

        pattern: ^sesrsc_(local_)?01[1-9A-HJ-NP-Za-km-z]{22}$

      - `created_at: string`

        When the resource was created.

        format: date-time

      - `description: string or null`

        What the file holds. Null if unset.

      - `instructions: string or null`

        How the agent should use the file. Null if unset.

      - `mount_path: string`

        Full path of the copied file in the sandbox.

      - `region: string`

        AWS Region of the bucket.

      - `s3_uri: string`

        The S3 object, with `{session_id}` filled in.

      - `updated_at: string`

        When the resource was last updated.

        format: date-time

    - `BetaManagedAgentsSandboxPathResource object`

      A folder or file that the session's sandbox already holds.

      - `type: "sandbox_path"`

      - `id: string`

        Unique identifier of the resource.

        pattern: ^sesrsc_(local_)?01[1-9A-HJ-NP-Za-km-z]{22}$

      - `created_at: string`

        When the resource was created.

        format: date-time

      - `description: string or null`

        What the path holds. Null if unset.

      - `instructions: string or null`

        How the agent should use the path. Null if unset.

      - `is_output: boolean`

        Whether the agent writes finished work here.

      - `path: string`

        Absolute path of the folder or file.

      - `updated_at: string`

        When the resource was last updated.

        format: date-time

  - `stats: BetaManagedAgentsSessionStats`

    Timing statistics for the session.

    - `active_seconds: optional number`

      Cumulative time in seconds the session spent in `running` status. Excludes idle time.

      format: double

    - `duration_seconds: optional number`

      Elapsed time since session creation in seconds. For terminated sessions, frozen at the final update.

      format: double

  - `status: "rescheduling" or "running" or "idle" or "terminated"`

    Current status of the session.

    - `"rescheduling"`

      Transient error occurred, retrying automatically.

    - `"running"`

      Agent is actively executing.

    - `"idle"`

      Agent is waiting for input, including user messages or tool confirmations. Sessions start in idle.

    - `"terminated"`

      Session has ended, either due to an error or completion.

  - `title: string or null`

    Human-readable session title. Null until set.

  - `updated_at: string`

    When the session was last updated.

    format: date-time

  - `usage: BetaManagedAgentsSessionUsage`

    Cumulative token usage for the session.

    - `active_seconds: optional number`

      Cumulative time in seconds during which the session had at least one thread in running status. Overlapping activity from concurrent threads is counted once, unlike `stats.active_seconds`, which sums each thread's own active time. This is the duration the session's runtime cost is priced on.

      format: double

    - `cache_creation: optional BetaManagedAgentsCacheCreationUsage`

      Tokens used to create prompt cache entries, broken down by cache TTL.

      - `ephemeral_1h_input_tokens: optional number`

        Tokens used to create 1-hour ephemeral cache entries.

        format: int64

      - `ephemeral_5m_input_tokens: optional number`

        Tokens used to create 5-minute ephemeral cache entries.

        format: int64

    - `cache_read_input_tokens: optional number`

      Total tokens read from prompt cache.

      format: int64

    - `input_tokens: optional number`

      Total input tokens consumed across all turns.

      format: int64

    - `list_cost: optional BetaMonetaryAmount or null`

      Cumulative list cost of the session across all turns, priced at public list rates. Absent until cost tracking is available for the session.

    - `output_tokens: optional number`

      Total output tokens generated across all turns.

      format: int64

    - `server_tool_use: optional BetaManagedAgentsServerToolUsage or null`

      Cumulative server-executed tool usage across all turns. Absent until server-tool tracking is available for the session.

      - `web_fetch_requests: optional number`

        Number of server-executed web fetch requests.

        format: int32

      - `web_search_requests: optional number`

        Number of server-executed web search requests.

        format: int32

  - `working_directory: string`

    Absolute path in the sandbox where the session's built-in tools start.

  - `execution_identity: optional BetaManagedAgentsBedrockExecutionIdentity or null`

    The IAM role that the session runs as, as an object: `{"type": "aws_role", "role_arn": "<role ARN>"}`. The role is set when the session is created and does not change. It is not the execution role of the sandbox that `environment_id` names. This field is null only for a session that was stored with no role, which no request can create.

    - `BetaManagedAgentsAWSRoleExecutionIdentity object`

      An AWS IAM role principal as returned in API responses.

      - `type: "aws_role"`

      - `role_arn: string`

        The IAM role's ARN.

#### Example

```bash
curl https://bedrock.$AWS_REGION.amazonaws.com/anthropic/v1/sessions/$SESSION_ID/archive \
    -X POST \
    -H 'anthropic-version: 2026-10-21' \
    -H 'anthropic-beta: managed-agents-2026-04-01' \
    --aws-sigv4 "aws:amz:$AWS_REGION:bedrock" \
    --user "$AWS_ACCESS_KEY_ID:$AWS_SECRET_ACCESS_KEY" \
    -H "x-amz-security-token: $AWS_SESSION_TOKEN"
```

##### Response (200)

```json
{
  "id": "sesn_011CZkZAtmR3yMPDzynEDxu7",
  "agent": {
    "id": "agent_011CZkYpogX7uDKUyvBTophP",
    "description": "A general-purpose starter agent.",
    "mcp_servers": [],
    "model": {
      "id": "us.anthropic.claude-sonnet-5-5",
      "effort": {
        "type": "low"
      },
      "inference_geo": "inference_geo",
      "speed": "standard"
    },
    "multiagent": null,
    "name": "My First Agent",
    "skills": [
      {
        "path": "/opt/company-skills",
        "type": "sandbox_path"
      }
    ],
    "system": "You are a general-purpose agent that can research, write code, run commands, and use connected tools to complete the user's task end to end.",
    "tools": [
      {
        "configs": [],
        "default_config": {
          "enabled": true,
          "permission_policy": {
            "type": "always_ask"
          }
        },
        "type": "agent_toolset_20260401"
      }
    ],
    "type": "agent",
    "version": 1
  },
  "archived_at": null,
  "budget": null,
  "created_at": "2026-03-15T10:00:00Z",
  "created_by": {
    "arn": "arn:aws:iam::111122223333:role/ExampleRole",
    "role_id": "AROAEXAMPLEID",
    "type": "role_actor"
  },
  "environment_id": "arn:aws:bedrock-agentcore:us-east-1:111122223333:runtime/example-sandbox-a1b2c3d4e5",
  "metadata": {
    "foo": "bar"
  },
  "outcome_evaluations": [],
  "resource_arn": null,
  "resources": [
    {
      "id": "sesrsc_011CZkZB2nPq8yVxKdE4wQ1b",
      "created_at": "2026-03-15T10:00:00Z",
      "description": "The finished claim report",
      "instructions": null,
      "is_output": true,
      "mount_as": "read_write",
      "mount_path": "/mnt/outputs",
      "region": "us-east-1",
      "s3_uri": "s3://acme-agents/outputs/sesn_011CZkZAtmR3yMPDzynEDxu7/",
      "type": "s3_mount",
      "updated_at": "2026-03-15T10:00:00Z"
    }
  ],
  "stats": {
    "active_seconds": 0,
    "duration_seconds": 0
  },
  "status": "idle",
  "title": "Claim 2291",
  "type": "session",
  "updated_at": "2026-03-15T10:00:00Z",
  "usage": {
    "active_seconds": 0,
    "cache_creation": {
      "ephemeral_1h_input_tokens": 0,
      "ephemeral_5m_input_tokens": 0
    },
    "cache_read_input_tokens": 0,
    "input_tokens": 0,
    "list_cost": {
      "amount": "2500",
      "currency": "USD"
    },
    "output_tokens": 0,
    "server_tool_use": {
      "web_fetch_requests": 0,
      "web_search_requests": 3
    }
  },
  "working_directory": "/mnt/workspace",
  "execution_identity": {
    "role_arn": "arn:aws:iam::111122223333:role/ExampleRole",
    "type": "aws_role"
  }
}
```

## Bedrock › Sessions › Events

### List Events

**GET** `/anthropic/v1/sessions/{session_id}/events`

Lists the session's events. The result of a built-in tool call can be a `user.tool_result` event or an `agent.tool_result` event, so handle both.

#### Path parameters

- `session_id: string`

  Session ID to list events for.

#### Query parameters

- `"created_at[gt]": optional string`

  Return events created after this time (exclusive). Compared against the event's `processed_at` value.

  format: date-time

- `"created_at[gte]": optional string`

  Return events created at or after this time (inclusive). Compared against the event's `processed_at` value.

  format: date-time

- `"created_at[lt]": optional string`

  Return events created before this time (exclusive). Compared against the event's `processed_at` value.

  format: date-time

- `"created_at[lte]": optional string`

  Return events created at or before this time (inclusive). Compared against the event's `processed_at` value.

  format: date-time

- `limit: optional number`

  Maximum results per page. Default 1000, maximum 1000.

  format: int32, maximum: 1000

- `order: optional "asc" or "desc"`

  Sort direction for results, ordered by the event's `processed_at`. Defaults to `asc` (chronological).

  - `"asc"`

  - `"desc"`

- `page: optional string`

  Opaque pagination cursor from a previous response's `next_page`.

- `"types[]": optional array of BetaManagedAgentsBedrockSessionEventType`

  Filter by event type. Values match the `type` field on returned events (for example, `user.message` or `agent.tool_use`). Omit to return all event types. If the service does not support MCP elicitation, a request that names `agent.mcp_elicitation` or `user.mcp_elicitation_response` fails with a 400 error. Send the request again without those types.

  - `"user.message"`

  - `"user.interrupt"`

  - `"user.tool_confirmation"`

  - `"user.custom_tool_result"`

  - `"user.define_outcome"`

  - `"user.tool_result"`

  - `"system.message"`

  - `"agent.custom_tool_use"`

  - `"agent.message"`

  - `"agent.thinking"`

  - `"agent.mcp_tool_use"`

  - `"agent.mcp_tool_result"`

  - `"agent.tool_use"`

  - `"agent.tool_result"`

  - `"agent.thread_message_received"`

  - `"agent.thread_message_sent"`

  - `"agent.thread_context_compacted"`

  - `"session.error"`

  - `"session.status_rescheduled"`

  - `"session.status_running"`

  - `"session.status_idle"`

  - `"session.status_terminated"`

  - `"session.thread_created"`

  - `"session.thread_status_running"`

  - `"session.thread_status_idle"`

  - `"session.thread_status_terminated"`

  - `"session.thread_status_rescheduled"`

  - `"session.updated"`

  - `"session.usage"`

  - `"agent.mcp_elicitation"`

  - `"user.mcp_elicitation_response"`

  - `"span.model_request_start"`

  - `"span.model_request_end"`

  - `"span.outcome_evaluation_start"`

  - `"span.outcome_evaluation_ongoing"`

  - `"span.outcome_evaluation_end"`

#### Headers

- `"anthropic-version": optional string`

  The version of the Claude API you want to use.

  Read more about versioning and our version history [here](https://platform.claude.com/docs/en/api/versioning?sdk=http).

- `"anthropic-beta": optional array of AnthropicBeta`

  This endpoint is in beta: requests must send `managed-agents-2026-04-01` in this header.

  - `string`

  - `"computer-use-2024-10-22"`

  - `"computer-use-2025-01-24"`

  - `"output-128k-2025-02-19"`

  - `"mcp-client-2025-04-04"`

  - `"mcp-client-2025-11-20"`

  - `"dev-full-thinking-2025-05-14"`

  - `"interleaved-thinking-2025-05-14"`

  - `"code-execution-2025-05-22"`

  - `"context-1m-2025-08-07"`

  - `"context-management-2025-06-27"`

  - `"model-context-window-exceeded-2025-08-26"`

  - `"fast-mode-2026-02-01"`

  - `"output-300k-2026-03-24"`

  - `"user-profiles-2026-03-24"`

  - `"user-profiles-2026-08-18"`

  - `"user-profiles-2026-09-04"`

  - `"advisor-tool-2026-03-01"`

  - `"managed-agents-2026-04-01"`

  - `"dreaming-2026-04-21"`

  - `"thinking-token-count-2026-05-13"`

  - `"server-side-fallback-2026-06-01"`

  - `"server-side-fallback-2026-07-01"`

  - `"fallback-credit-2026-06-01"`

  - `"fallback-credit-2026-07-01"`

  - `"agent-memory-2026-07-22"`

  - `"mid-conversation-tool-changes-2026-07-01"`

  - `"compact-2026-01-12"`

  - `"computer-use-2025-11-24"`

  - `"mcp-tunnels-2026-06-22"`

  - `"structured-outputs-2025-11-13"`

  - `"task-budgets-2026-03-13"`

  - `"thinking-display-updates-2026-08-18"`

  - `"mid-conversation-output-config-2026-07-01"`

  - `"thinking-binding-controls-2026-08-01"`

  - `"mid-conversation-system-clear-at-2026-08-21"`

  - `"compact-2026-09-04"`

  - `"inline-tools-2026-09-15"`

  - `"mcp-client-2026-09-15"`

  - `"ce-plugins-2026-09-01"`

  - `"spend-limit-reads-2026-09-26"`

  - `"telemetry-destinations-2026-08-11"`

  - `"webhooks-2026-10-07"`

  - `"admin-user-sign-out-2026-10-08"`

  - `"message-threads-2026-08-12"`

  - `"analytics-usage-cost-2026-08-24"`

  - `"experimental-claude-tag-2026-10-21"`

  - `"admin-ip-allowlist-2026-10-22"`

  - `"ce-claude-code-managed-settings-2026-10-06"`

  - `"ce-connectors-2026-09-16"`

  - `"ce-project-tags-2026-10-09"`

  - `"efs-2026-10-01"`

  - `"google-managed-data-controls-2026-09-01"`

  - `"mcp-client-2026-11-21"`

  - `"platform-efs-attestation-2026-11-05"`

  - `"resumption-2026-10-08"`

  - `"thinking-display-titles-2026-12-01"`

  - `"user-profiles-billing-2026-10-01"`

#### Returns

- `data: array of BetaManagedAgentsBedrockSessionEvent`

  Events for the session, ordered by `processed_at`.

  - `BetaManagedAgentsBedrockUserMessageEvent object`

    A user message event in the session conversation.

    - `type: "user.message"`

    - `id: string`

      Unique identifier for this event.

      pattern: ^sevt_(local_)?01[1-9A-HJ-NP-Za-km-z]{22}$

    - `content: array of BetaManagedAgentsTextBlock or BetaManagedAgentsImageBlock or BetaManagedAgentsDocumentBlock or BetaManagedAgentsRedactedBlock`

      Array of content blocks comprising the user message.

      - `BetaManagedAgentsTextBlock object`

        Regular text content.

        - `type: "text"`

        - `text: string`

          The text content.

          minLength: 1

      - `BetaManagedAgentsImageBlock object`

        Image content specified directly as base64 data or as a reference via a URL.

        - `type: "image"`

        - `source: BetaManagedAgentsBase64ImageSource or BetaManagedAgentsURLImageSource or BetaManagedAgentsFileImageSource`

          The source of the image data.

          - `BetaManagedAgentsBase64ImageSource object`

            Base64-encoded image data.

            - `type: "base64"`

            - `data: string`

              Base64-encoded image data.

              minLength: 1

            - `media_type: string`

              MIME type of the image (e.g., "image/png", "image/jpeg", "image/gif", "image/webp").

              minLength: 1

          - `BetaManagedAgentsURLImageSource object`

            Image referenced by URL.

            - `type: "url"`

            - `url: string`

              URL of the image to fetch.

              minLength: 1

          - `BetaManagedAgentsFileImageSource object`

            Image referenced by file ID.

            - `type: "file"`

            - `file_id: string`

              ID of a previously uploaded file.

              minLength: 1

      - `BetaManagedAgentsDocumentBlock object`

        Document content, either specified directly as base64 data, as text, or as a reference via a URL.

        - `type: "document"`

        - `source: BetaManagedAgentsBase64DocumentSource or BetaManagedAgentsPlainTextDocumentSource or BetaManagedAgentsURLDocumentSource or BetaManagedAgentsFileDocumentSource`

          The source of the document data.

          - `BetaManagedAgentsBase64DocumentSource object`

            Base64-encoded document data.

            - `type: "base64"`

            - `data: string`

              Base64-encoded document data.

              minLength: 1

            - `media_type: string`

              MIME type of the document (e.g., "application/pdf").

              minLength: 1

          - `BetaManagedAgentsPlainTextDocumentSource object`

            Plain text document content.

            - `type: "text"`

            - `data: string`

              The plain text content.

              minLength: 1

            - `media_type: "text/plain"`

              MIME type of the text content. Must be "text/plain".

          - `BetaManagedAgentsURLDocumentSource object`

            Document referenced by URL.

            - `type: "url"`

            - `url: string`

              URL of the document to fetch.

              minLength: 1

          - `BetaManagedAgentsFileDocumentSource object`

            Document referenced by file ID.

            - `type: "file"`

            - `file_id: string`

              ID of a previously uploaded file.

              minLength: 1

        - `context: optional string or null`

          Additional context about the document for the model.

        - `title: optional string or null`

          The title of the document.

      - `BetaManagedAgentsRedactedBlock object`

        Placeholder for content withheld by Anthropic model policy.

        - `type: "redacted"`

    - `sent_by: BetaManagedAgentsCallerIdentity or null`

      The caller that sent this event. Null when no sender was recorded.

      - `BetaManagedAgentsPersonActor object`

        A person who signed in through an identity provider.

        - `type: "person_actor"`

        - `issuer: string`

          The person's identity provider.

          maxLength: 512

        - `subject: string`

          The person's subject at that identity provider.

          maxLength: 1024

      - `BetaManagedAgentsRoleActor object`

        An IAM role.

        - `type: "role_actor"`

        - `arn: string`

          The IAM role's ARN.

          maxLength: 768

        - `role_id: string`

          The IAM role's unique ID.

          maxLength: 128

      - `BetaManagedAgentsIAMUserActor object`

        An IAM user.

        - `type: "iam_user_actor"`

        - `arn: string`

          The IAM user's ARN at the time of the request. Renaming the user changes its ARN and not its ID.

          maxLength: 768

        - `iam_user_id: string`

          The IAM user's unique ID.

          maxLength: 128

      - `BetaManagedAgentsRootUserActor object`

        The root user of an AWS account.

        - `type: "root_user_actor"`

        - `arn: string`

          The root user's ARN.

          maxLength: 768

    - `processed_at: optional string`

      Timestamp when the agent finished processing this message. Omitted while the event is queued.

      format: date-time

  - `BetaManagedAgentsBedrockUserInterruptEvent object`

    An interrupt event that pauses agent execution and returns control to the user.

    - `type: "user.interrupt"`

    - `id: string`

      Unique identifier for this event.

      pattern: ^sevt_(local_)?01[1-9A-HJ-NP-Za-km-z]{22}$

    - `sent_by: BetaManagedAgentsCallerIdentity or null`

      The caller that sent this event. Null when no sender was recorded.

    - `processed_at: optional string`

      Timestamp when the interrupt was processed. Omitted while the event is queued.

      format: date-time

    - `session_thread_id: optional string`

      If absent, interrupts every non-archived thread in a multiagent session (or the primary alone in a single-agent session). If present, interrupts only the named thread.

      pattern: ^sthr_(local_)?01[1-9A-HJ-NP-Za-km-z]{22}$

  - `BetaManagedAgentsBedrockUserToolConfirmationEvent object`

    A tool confirmation event that approves or denies a pending tool execution.

    - `type: "user.tool_confirmation"`

    - `id: string`

      Unique identifier for this event.

      pattern: ^sevt_(local_)?01[1-9A-HJ-NP-Za-km-z]{22}$

    - `result: "allow" or "deny"`

      The confirmation result: 'allow' or 'deny'.

      - `"allow"`

      - `"deny"`

    - `sent_by: BetaManagedAgentsCallerIdentity or null`

      The caller that sent this event. Null when no sender was recorded.

    - `tool_use_id: string`

      The id of the `agent.tool_use`, `agent.mcp_tool_use` or `agent.custom_tool_use` event this confirmation answers. That event has `evaluated_permission` `ask`. A `session.status_idle` event's `stop_reason.event_ids` field can also list the id, but that event can come much later, or never.

      pattern: ^(sevt_|toolu_)[A-Za-z0-9_-]+$

    - `deny_message: optional string`

      Message providing context for a 'deny' decision.

    - `processed_at: optional string`

      Timestamp when the confirmation was processed. Omitted while the event is queued.

      format: date-time

    - `session_thread_id: optional string`

      Set by the server to the subagent thread this confirmation was routed to. Omitted when it was routed to the primary thread.

      pattern: ^sthr_(local_)?01[1-9A-HJ-NP-Za-km-z]{22}$

  - `BetaManagedAgentsBedrockUserCustomToolResultEvent object`

    Event sent by the client providing the result of a custom tool execution.

    - `type: "user.custom_tool_result"`

    - `id: string`

      Unique identifier for this event.

      pattern: ^sevt_(local_)?01[1-9A-HJ-NP-Za-km-z]{22}$

    - `custom_tool_use_id: string`

      The id of the `agent.custom_tool_use` event this result corresponds to. A `session.status_idle` event's `stop_reason.event_ids` field can also list the id, but that event can come much later, or never.

    - `sent_by: BetaManagedAgentsCallerIdentity or null`

      The caller that sent this event. Null when no sender was recorded.

    - `content: optional array of BetaManagedAgentsTextBlock or BetaManagedAgentsImageBlock or BetaManagedAgentsDocumentBlock or BetaManagedAgentsSearchResultBlock`

      The result content returned by the tool.

      - `BetaManagedAgentsTextBlock object`

        Regular text content.

      - `BetaManagedAgentsImageBlock object`

        Image content specified directly as base64 data or as a reference via a URL.

      - `BetaManagedAgentsDocumentBlock object`

        Document content, either specified directly as base64 data, as text, or as a reference via a URL.

      - `BetaManagedAgentsSearchResultBlock object`

        A block containing a web search result.

        - `type: "search_result"`

        - `citations: BetaManagedAgentsSearchResultCitations`

          Citation settings for this search result.

          - `enabled: boolean`

            Whether citations are enabled for this search result.

        - `content: array of BetaManagedAgentsSearchResultContent`

          Array of text content blocks from the search result.

          - `type: "text"`

          - `text: string`

            The text content.

            minLength: 1

        - `source: string`

          The URL source of the search result.

          minLength: 1

        - `title: string`

          The title of the search result.

          minLength: 1

    - `is_error: optional boolean`

      Whether the tool execution resulted in an error.

    - `processed_at: optional string`

      Timestamp when this result was processed. Omitted while the event is queued.

      format: date-time

    - `session_thread_id: optional string`

      Set by the server to the subagent thread this result was routed to. Omitted when it was routed to the primary thread.

      pattern: ^sthr_(local_)?01[1-9A-HJ-NP-Za-km-z]{22}$

  - `BetaManagedAgentsBedrockUserDefineOutcomeEvent object`

    A stored `user.define_outcome` event. It holds the server-generated `outcome_id` that the `span.outcome_evaluation_*` events reference. Amazon Bedrock does not support outcomes: a request that sends this event fails with a 400 error. When the error has details, `error.details.error_code` is `feature_unsupported_on_platform`.

    - `type: "user.define_outcome"`

    - `id: string`

      Unique identifier for this event.

      pattern: ^sevt_(local_)?01[1-9A-HJ-NP-Za-km-z]{22}$

    - `description: string`

      What the agent should produce. Copied from the input event.

    - `max_iterations: number or null`

      Evaluate-then-revise cycles before giving up. Null when the input event set none.

      format: int32

    - `outcome_id: string`

      Server-generated `outc_` ID for this outcome. Referenced by `span.outcome_evaluation_*` events and the session's `outcome_evaluations` list.

      pattern: ^outc_(local_)?01[1-9A-HJ-NP-Za-km-z]{22}$

    - `processed_at: string`

      The arrival time while the outcome waits, then the time the server processed the event.

      format: date-time

    - `rubric: BetaManagedAgentsFileRubric or BetaManagedAgentsTextRubric`

      How to grade the outcome.

      - `BetaManagedAgentsFileRubric object`

        Rubric referenced by a file uploaded via the Files API.

        - `type: "file"`

        - `file_id: string`

          ID of the rubric file.

      - `BetaManagedAgentsTextRubric object`

        Rubric content provided inline as text.

        - `type: "text"`

        - `content: string`

          Rubric content. Plain text or markdown — the grader treats it as freeform text.

    - `sent_by: BetaManagedAgentsCallerIdentity or null`

      The caller that sent this event. Null when no sender was recorded.

  - `BetaManagedAgentsUserToolResultEvent object`

    Event sent by the client providing the result of an agent-toolset tool execution. Only valid on `self_hosted` environments, where sandbox-routed tools are executed by the client rather than the server.

    - `type: "user.tool_result"`

    - `id: string`

      Unique identifier for this event.

    - `tool_use_id: string`

      The id of the `agent.tool_use` event this result corresponds to, which can be found in the last `session.status_idle` [event's](https://platform.claude.com/docs/en/api/beta/sessions/events/list?sdk=http#beta_managed_agents_session_requires_action.event_ids) `stop_reason.event_ids` field. If the session has `async_tools` enabled, the session may never enter the idle state, so watch for `agent.tool_use` events and not session status. Run a call only if its `evaluated_permission` is `allow`, or after a `user.tool_confirmation` allows it.

    - `content: optional array of BetaManagedAgentsTextBlock or BetaManagedAgentsImageBlock or BetaManagedAgentsDocumentBlock or BetaManagedAgentsSearchResultBlock`

      The result content returned by the tool.

      - `BetaManagedAgentsTextBlock object`

        Regular text content.

      - `BetaManagedAgentsImageBlock object`

        Image content specified directly as base64 data or as a reference via a URL.

      - `BetaManagedAgentsDocumentBlock object`

        Document content, either specified directly as base64 data, as text, or as a reference via a URL.

      - `BetaManagedAgentsSearchResultBlock object`

        A block containing a web search result.

    - `is_error: optional boolean or null`

      Whether the tool execution resulted in an error.

    - `processed_at: optional string or null`

      Timestamp when this result was processed.

      format: date-time

    - `session_thread_id: optional string or null`

      Set by the server to the subagent thread this result was routed to. Omitted when it was routed to the primary thread.

  - `BetaManagedAgentsBedrockSystemMessageEvent object`

    A mid-conversation system message event. Carries system-role content that is appended to the session as a `role: "system"` turn.

    - `type: "system.message"`

    - `id: string`

      Unique identifier for this event.

      pattern: ^sevt_(local_)?01[1-9A-HJ-NP-Za-km-z]{22}$

    - `content: array of BetaManagedAgentsSystemContentBlock`

      System content blocks. Text-only.

      - `type: "text"`

      - `text: string`

        The text content.

        minLength: 1

    - `sent_by: BetaManagedAgentsCallerIdentity or null`

      The caller that sent this event. Null when no sender was recorded.

    - `processed_at: optional string`

      Timestamp when this system message was processed. Omitted while the event is queued.

      format: date-time

  - `BetaManagedAgentsAgentCustomToolUseEvent object`

    Event emitted when the agent calls a custom tool. When `evaluated_permission` is present, act on it as soon as this event arrives, without waiting for `session.status_idle`: on `allow`, run the tool and send `user.custom_tool_result`; on `ask`, send `user.tool_confirmation`; on `deny`, do not run the tool. The session stays `running` while it has other work to do, so an idle event for this call can come much later, or never. When `evaluated_permission` is absent, no decision is shown and the server may have refused the call: run it only once a `session.status_idle` lists its id in `stop_reason.event_ids`, even if that takes a long time or never happens. In either case, the server can close a call before the client answers it, for example at an interrupt: a result for this event's id that the client did not send then appears on the thread that made the call. The call is then over: do not start the tool, stop it if it is running, and send nothing more for this id.

    - `type: "agent.custom_tool_use"`

    - `id: string`

      Unique identifier for this event.

    - `input: map[unknown]`

      Input parameters for the tool call.

    - `name: string`

      Name of the custom tool being called.

    - `processed_at: string`

      Timestamp when this tool use was processed.

      format: date-time

    - `evaluated_permission: optional BetaManagedAgentsAgentEvaluatedPermission`

      The server's permission decision for this call. allow: the call waits for the client to run the tool and send `user.custom_tool_result`. ask: the call waits for a `user.tool_confirmation` naming this event's id; if the client allows the call, it then runs the tool and sends `user.custom_tool_result` for the same id, and no new `agent.custom_tool_use` event comes for it. deny: the call is not for the client to run; the server closes it with an error result itself, and any result the client sends for this id has no effect. Can be absent, for example on events recorded before custom tools carried a permission policy. An absent value is not a decision, and the server may have refused the call: run such a call only once a `session.status_idle` lists its id in `stop_reason.event_ids`. If `evaluated_permission` is present, do not wait for an idle event.

      - `"allow"`

      - `"ask"`

      - `"deny"`

    - `evaluation: optional BetaManagedAgentsAgentToolEvaluation`

      Which resolved permission_policy produced evaluated_permission: always_allow, always_ask, or auto (with the server's per-invocation judgement). Absent when evaluated_permission is absent, and when the server refused the call before any policy applied (for example, the tool was removed from the session); such a refusal has evaluated_permission deny.

      - `BetaManagedAgentsAgentToolEvaluationAlwaysAllow object`

        The resolved permission_policy was always_allow; accompanies evaluated_permission "allow".

        - `type: "always_allow"`

      - `BetaManagedAgentsAgentToolEvaluationAlwaysAsk object`

        The resolved permission_policy was always_ask; accompanies evaluated_permission "ask".

        - `type: "always_ask"`

      - `BetaManagedAgentsAgentToolEvaluationAuto object`

        The resolved permission_policy was auto: the server judged this invocation individually.

        - `type: "auto"`

        - `evaluated_permission: BetaManagedAgentsAgentAutoEvaluatedPermission`

          The server's judgement for this invocation.

          - `BetaManagedAgentsAgentAutoEvaluatedPermissionAllow object`

            The server judged the invocation safe to execute without client approval.

            - `type: "allow"`

          - `BetaManagedAgentsAgentAutoEvaluatedPermissionAsk object`

            The server reached no judgement; the invocation is held for client approval.

            - `type: "ask"`

            - `reason_code: string`

              The judgement's grounds in registry-bound terms, for client branching and audit rather than end-user display. Open registry; currently "indeterminate" (no judgement was reached). Clients must tolerate values outside this set.

              maxLength: 64

          - `BetaManagedAgentsAgentAutoEvaluatedPermissionDeny object`

            The server judged the invocation high-risk, or reached no judgement and did not hold it for client approval (for example, because the organization is out of credits or has reached a spend limit): it is not executed, and an error tool result is appended in its place.

            - `type: "deny"`

            - `reason_code: string`

              The judgement's grounds in registry-bound terms. Open registry; currently "high_risk" (judged high-risk; the call does not run) and "indeterminate" (no judgement was reached; the call does not run). Clients must tolerate values outside this set.

              maxLength: 64

    - `session_thread_id: optional string or null`

      When set, this event was cross-posted from a subagent's thread to surface its custom tool use on the primary thread's stream. Empty on the thread's own events. Informational only: the server routes the matching `user.custom_tool_result` by `custom_tool_use_id`, so clients do not send it back.

  - `BetaManagedAgentsAgentMessageEvent object`

    An agent response event in the session conversation.

    - `type: "agent.message"`

    - `id: string`

      Unique identifier for this event.

    - `content: array of BetaManagedAgentsTextBlock or BetaManagedAgentsRedactedBlock`

      Array of text blocks comprising the agent response.

      - `BetaManagedAgentsTextBlock object`

        Regular text content.

      - `BetaManagedAgentsRedactedBlock object`

        Placeholder for content withheld by Anthropic model policy.

    - `processed_at: string`

      Timestamp when this response was generated.

      format: date-time

  - `BetaManagedAgentsAgentThinkingEvent object`

    Indicates the agent is making forward progress via extended thinking. A progress signal, not a content carrier.

    - `type: "agent.thinking"`

    - `id: string`

      Unique identifier for this event.

    - `processed_at: string`

      Timestamp when this thinking was produced.

      format: date-time

  - `BetaManagedAgentsAgentMCPToolUseEvent object`

    Event emitted when the agent invokes a tool provided by an MCP server.

    - `type: "agent.mcp_tool_use"`

    - `id: string`

      Unique identifier for this event.

    - `input: map[unknown]`

      Input parameters for the tool call.

    - `mcp_server_name: string`

      Name of the MCP server providing the tool.

    - `name: string`

      Name of the MCP tool being used.

    - `processed_at: string`

      Timestamp when this event was processed.

      format: date-time

    - `evaluated_permission: optional BetaManagedAgentsAgentEvaluatedPermission`

      The evaluated permission policy for this tool invocation.

    - `evaluation: optional BetaManagedAgentsAgentToolEvaluation`

      Which resolved permission_policy produced evaluated_permission: always_allow, always_ask, or auto (with the server's per-invocation judgement). Absent only when the server refused the call before any policy applied (for example, the named tool is not enabled in the session); such a refusal has evaluated_permission deny. An event recorded before this field existed reads as the arm its evaluated_permission implies (always_allow for allow, always_ask for ask).

    - `session_thread_id: optional string or null`

      When set, this event was cross-posted from a subagent's thread to surface its permission request on the primary thread's stream. Empty on the thread's own events. Informational only: the server routes the matching `user.tool_confirmation` by `tool_use_id`, so clients do not send it back.

  - `BetaManagedAgentsBedrockAgentMCPToolResultEvent object`

    Event representing the result of an MCP tool execution.

    - `type: "agent.mcp_tool_result"`

    - `id: string`

      Unique identifier for this event.

      pattern: ^sevt_(local_)?01[1-9A-HJ-NP-Za-km-z]{22}$

    - `content: array of BetaManagedAgentsTextBlock or BetaManagedAgentsImageBlock or BetaManagedAgentsDocumentBlock or BetaManagedAgentsSearchResultBlock`

      The result content returned by the tool.

      - `BetaManagedAgentsTextBlock object`

        Regular text content.

      - `BetaManagedAgentsImageBlock object`

        Image content specified directly as base64 data or as a reference via a URL.

      - `BetaManagedAgentsDocumentBlock object`

        Document content, either specified directly as base64 data, as text, or as a reference via a URL.

      - `BetaManagedAgentsSearchResultBlock object`

        A block containing a web search result.

    - `is_error: boolean`

      Whether the tool execution resulted in an error.

    - `mcp_tool_use_id: string`

      The id of the `agent.mcp_tool_use` event this result corresponds to.

      pattern: ^sevt_(local_)?01[1-9A-HJ-NP-Za-km-z]{22}$

    - `processed_at: string or null`

      Timestamp when this event was processed. Null while the result is queued.

      format: date-time

  - `BetaManagedAgentsAgentToolUseEvent object`

    Event emitted when the agent invokes a built-in agent tool.

    - `type: "agent.tool_use"`

    - `id: string`

      Unique identifier for this event.

    - `input: map[unknown]`

      Input parameters for the tool call.

    - `name: string`

      Name of the agent tool being used.

    - `processed_at: string`

      Timestamp when this event was processed.

      format: date-time

    - `evaluated_permission: optional BetaManagedAgentsAgentEvaluatedPermission`

      The evaluated permission policy for this tool invocation.

    - `evaluation: optional BetaManagedAgentsAgentToolEvaluation`

      Which resolved permission_policy produced evaluated_permission: always_allow, always_ask, or auto (with the server's per-invocation judgement). Absent only when the server refused the call before any policy applied (for example, the named tool is not enabled in the session); such a refusal has evaluated_permission deny. An event recorded before this field existed reads as the arm its evaluated_permission implies (always_allow for allow, always_ask for ask).

    - `session_thread_id: optional string or null`

      When set, this event was cross-posted from a subagent's thread to surface its permission request on the primary thread's stream. Empty on the thread's own events. Informational only: the server routes the matching `user.tool_confirmation` or `user.tool_result` by `tool_use_id`, so clients do not send it back.

  - `BetaManagedAgentsBedrockAgentToolResultEvent object`

    The result of a tool call that the service ran or ended itself, such as a memory tool call, or a built-in tool call that was interrupted or denied. A call that goes to the sandbox normally gets a `user.tool_result` event instead, even when the sandbox does not start or stops answering. Clients cannot send either event.

    - `type: "agent.tool_result"`

    - `id: string`

      Unique identifier for this event.

      pattern: ^sevt_(local_)?01[1-9A-HJ-NP-Za-km-z]{22}$

    - `content: array of BetaManagedAgentsTextBlock or BetaManagedAgentsImageBlock or BetaManagedAgentsDocumentBlock or BetaManagedAgentsSearchResultBlock`

      The result content returned by the tool.

      - `BetaManagedAgentsTextBlock object`

        Regular text content.

      - `BetaManagedAgentsImageBlock object`

        Image content specified directly as base64 data or as a reference via a URL.

      - `BetaManagedAgentsDocumentBlock object`

        Document content, either specified directly as base64 data, as text, or as a reference via a URL.

      - `BetaManagedAgentsSearchResultBlock object`

        A block containing a web search result.

    - `is_error: boolean`

      Whether the tool execution resulted in an error.

    - `processed_at: string or null`

      Timestamp when this event was processed. Null while the result is queued.

      format: date-time

    - `tool_use_id: string`

      The id of the `agent.tool_use` event this result corresponds to.

      pattern: ^sevt_(local_)?01[1-9A-HJ-NP-Za-km-z]{22}$

  - `BetaManagedAgentsAgentThreadMessageReceivedEvent object`

    Delivery event written to the target thread's input stream when an agent-to-agent message arrives.

    - `type: "agent.thread_message_received"`

    - `id: string`

      Unique identifier for this event.

    - `content: array of BetaManagedAgentsTextBlock or BetaManagedAgentsImageBlock or BetaManagedAgentsDocumentBlock or BetaManagedAgentsRedactedBlock`

      Message content blocks.

      - `BetaManagedAgentsTextBlock object`

        Regular text content.

      - `BetaManagedAgentsImageBlock object`

        Image content specified directly as base64 data or as a reference via a URL.

      - `BetaManagedAgentsDocumentBlock object`

        Document content, either specified directly as base64 data, as text, or as a reference via a URL.

      - `BetaManagedAgentsRedactedBlock object`

        Placeholder for content withheld by Anthropic model policy.

    - `from_session_thread_id: string`

      Public `sthr_` ID of the thread that sent the message.

    - `processed_at: string`

      Timestamp when the message was received.

      format: date-time

    - `from_agent_name: optional string or null`

      Name of the callable agent this message came from. Absent when received from the primary agent.

  - `BetaManagedAgentsAgentThreadMessageSentEvent object`

    Observability event emitted to the sender's output stream when an agent-to-agent message is sent.

    - `type: "agent.thread_message_sent"`

    - `id: string`

      Unique identifier for this event.

    - `content: array of BetaManagedAgentsTextBlock or BetaManagedAgentsImageBlock or BetaManagedAgentsDocumentBlock or BetaManagedAgentsRedactedBlock`

      Message content blocks.

      - `BetaManagedAgentsTextBlock object`

        Regular text content.

      - `BetaManagedAgentsImageBlock object`

        Image content specified directly as base64 data or as a reference via a URL.

      - `BetaManagedAgentsDocumentBlock object`

        Document content, either specified directly as base64 data, as text, or as a reference via a URL.

      - `BetaManagedAgentsRedactedBlock object`

        Placeholder for content withheld by Anthropic model policy.

    - `processed_at: string`

      Timestamp when the message was sent.

      format: date-time

    - `to_session_thread_id: string`

      Public `sthr_` ID of the thread the message was sent to.

    - `to_agent_name: optional string or null`

      Name of the callable agent this message was sent to. Absent when sent to the primary agent.

  - `BetaManagedAgentsAgentThreadContextCompactedEvent object`

    Indicates that context compaction (summarization) occurred during the session.

    - `type: "agent.thread_context_compacted"`

    - `id: string`

      Unique identifier for this event.

    - `processed_at: string`

      Timestamp when compaction was processed.

      format: date-time

  - `BetaManagedAgentsBedrockSessionErrorEvent object`

    An error event indicating a problem occurred during session execution.

    - `type: "session.error"`

    - `id: string`

      Unique identifier for this event.

      pattern: ^sevt_(local_)?01[1-9A-HJ-NP-Za-km-z]{22}$

    - `error: BetaManagedAgentsUnknownErrorObject or BetaManagedAgentsModelOverloadedErrorObject or BetaManagedAgentsModelRateLimitedErrorObject or 11 more`

      - `BetaManagedAgentsUnknownErrorObject object`

        An unknown or unexpected error occurred during session execution. A fallback variant; clients that don't recognize a new error code can match on `retry_status` and `message` alone.

        - `type: "unknown_error"`

        - `message: string`

          Human-readable error description.

        - `retry_status: BetaManagedAgentsRetryStatusRetrying or BetaManagedAgentsRetryStatusExhausted or BetaManagedAgentsRetryStatusTerminal`

          What the client should do next.

          - `BetaManagedAgentsRetryStatusRetrying object`

            The server is retrying automatically. Client should wait; the same error type may fire again as retrying, then once as exhausted when the retry budget runs out.

            - `type: "retrying"`

          - `BetaManagedAgentsRetryStatusExhausted object`

            This turn is dead and the session returns to idle. Client may send a new prompt. User messages that the agent has not yet read stay queued for a later turn. If the session has `async_tools` enabled, it can stay `running` with no time limit. The client can send a new prompt before it goes idle, which can end open tool calls. It can also go idle with `requires_action` if a tool call still waits on the client.

            - `type: "exhausted"`

          - `BetaManagedAgentsRetryStatusTerminal object`

            The session encountered a terminal error and will transition to `terminated` state.

            - `type: "terminal"`

      - `BetaManagedAgentsModelOverloadedErrorObject object`

        The model is currently overloaded. Emitted after automatic retries are exhausted.

        - `type: "model_overloaded_error"`

        - `message: string`

          Human-readable error description.

        - `retry_status: BetaManagedAgentsRetryStatusRetrying or BetaManagedAgentsRetryStatusExhausted or BetaManagedAgentsRetryStatusTerminal`

          What the client should do next.

          - `BetaManagedAgentsRetryStatusRetrying object`

            The server is retrying automatically. Client should wait; the same error type may fire again as retrying, then once as exhausted when the retry budget runs out.

          - `BetaManagedAgentsRetryStatusExhausted object`

            This turn is dead and the session returns to idle. Client may send a new prompt. User messages that the agent has not yet read stay queued for a later turn. If the session has `async_tools` enabled, it can stay `running` with no time limit. The client can send a new prompt before it goes idle, which can end open tool calls. It can also go idle with `requires_action` if a tool call still waits on the client.

          - `BetaManagedAgentsRetryStatusTerminal object`

            The session encountered a terminal error and will transition to `terminated` state.

      - `BetaManagedAgentsModelRateLimitedErrorObject object`

        The model request was rate-limited.

        - `type: "model_rate_limited_error"`

        - `message: string`

          Human-readable error description.

        - `retry_status: BetaManagedAgentsRetryStatusRetrying or BetaManagedAgentsRetryStatusExhausted or BetaManagedAgentsRetryStatusTerminal`

          What the client should do next.

          - `BetaManagedAgentsRetryStatusRetrying object`

            The server is retrying automatically. Client should wait; the same error type may fire again as retrying, then once as exhausted when the retry budget runs out.

          - `BetaManagedAgentsRetryStatusExhausted object`

            This turn is dead and the session returns to idle. Client may send a new prompt. User messages that the agent has not yet read stay queued for a later turn. If the session has `async_tools` enabled, it can stay `running` with no time limit. The client can send a new prompt before it goes idle, which can end open tool calls. It can also go idle with `requires_action` if a tool call still waits on the client.

          - `BetaManagedAgentsRetryStatusTerminal object`

            The session encountered a terminal error and will transition to `terminated` state.

      - `BetaManagedAgentsModelRequestFailedErrorObject object`

        A model request failed for a reason other than overload or rate-limiting.

        - `type: "model_request_failed_error"`

        - `message: string`

          Human-readable error description.

        - `retry_status: BetaManagedAgentsRetryStatusRetrying or BetaManagedAgentsRetryStatusExhausted or BetaManagedAgentsRetryStatusTerminal`

          What the client should do next.

          - `BetaManagedAgentsRetryStatusRetrying object`

            The server is retrying automatically. Client should wait; the same error type may fire again as retrying, then once as exhausted when the retry budget runs out.

          - `BetaManagedAgentsRetryStatusExhausted object`

            This turn is dead and the session returns to idle. Client may send a new prompt. User messages that the agent has not yet read stay queued for a later turn. If the session has `async_tools` enabled, it can stay `running` with no time limit. The client can send a new prompt before it goes idle, which can end open tool calls. It can also go idle with `requires_action` if a tool call still waits on the client.

          - `BetaManagedAgentsRetryStatusTerminal object`

            The session encountered a terminal error and will transition to `terminated` state.

      - `BetaManagedAgentsMCPConnectionFailedErrorObject object`

        Failed to connect to an MCP server.

        - `type: "mcp_connection_failed_error"`

        - `mcp_server_name: string`

          Name of the MCP server that failed to connect.

        - `message: string`

          Human-readable error description.

        - `retry_status: BetaManagedAgentsRetryStatusRetrying or BetaManagedAgentsRetryStatusExhausted or BetaManagedAgentsRetryStatusTerminal`

          What the client should do next.

          - `BetaManagedAgentsRetryStatusRetrying object`

            The server is retrying automatically. Client should wait; the same error type may fire again as retrying, then once as exhausted when the retry budget runs out.

          - `BetaManagedAgentsRetryStatusExhausted object`

            This turn is dead and the session returns to idle. Client may send a new prompt. User messages that the agent has not yet read stay queued for a later turn. If the session has `async_tools` enabled, it can stay `running` with no time limit. The client can send a new prompt before it goes idle, which can end open tool calls. It can also go idle with `requires_action` if a tool call still waits on the client.

          - `BetaManagedAgentsRetryStatusTerminal object`

            The session encountered a terminal error and will transition to `terminated` state.

      - `BetaManagedAgentsMCPAuthenticationFailedErrorObject object`

        Authentication to an MCP server failed.

        - `type: "mcp_authentication_failed_error"`

        - `mcp_server_name: string`

          Name of the MCP server that failed authentication.

        - `message: string`

          Human-readable error description.

        - `retry_status: BetaManagedAgentsRetryStatusRetrying or BetaManagedAgentsRetryStatusExhausted or BetaManagedAgentsRetryStatusTerminal`

          What the client should do next.

          - `BetaManagedAgentsRetryStatusRetrying object`

            The server is retrying automatically. Client should wait; the same error type may fire again as retrying, then once as exhausted when the retry budget runs out.

          - `BetaManagedAgentsRetryStatusExhausted object`

            This turn is dead and the session returns to idle. Client may send a new prompt. User messages that the agent has not yet read stay queued for a later turn. If the session has `async_tools` enabled, it can stay `running` with no time limit. The client can send a new prompt before it goes idle, which can end open tool calls. It can also go idle with `requires_action` if a tool call still waits on the client.

          - `BetaManagedAgentsRetryStatusTerminal object`

            The session encountered a terminal error and will transition to `terminated` state.

      - `BetaManagedAgentsToolUseLimitReachedErrorObject object`

        The turn stopped at one of two limits on tool use, not because a request failed. One limit is on tool-use rounds (one model response that calls tools, plus running those tools, is one round). The other is on model responses in a row that each request a single tool call and are cut off by the model's output or context limit before the call is complete. None of those calls runs. `message` states the limit that applied. The thread goes idle with `stop_reason: retries_exhausted` (a child thread then terminates); the next `user.message` starts a new turn. If the session has `async_tools` enabled, the thread can stay `running` first. It can also go idle with `requires_action`, without terminating, if a tool call still waits on the client.

        - `type: "tool_use_limit_reached_error"`

        - `message: string`

          Human-readable error description.

        - `retry_status: BetaManagedAgentsRetryStatusRetrying or BetaManagedAgentsRetryStatusExhausted or BetaManagedAgentsRetryStatusTerminal`

          What the client should do next.

          - `BetaManagedAgentsRetryStatusRetrying object`

            The server is retrying automatically. Client should wait; the same error type may fire again as retrying, then once as exhausted when the retry budget runs out.

          - `BetaManagedAgentsRetryStatusExhausted object`

            This turn is dead and the session returns to idle. Client may send a new prompt. User messages that the agent has not yet read stay queued for a later turn. If the session has `async_tools` enabled, it can stay `running` with no time limit. The client can send a new prompt before it goes idle, which can end open tool calls. It can also go idle with `requires_action` if a tool call still waits on the client.

          - `BetaManagedAgentsRetryStatusTerminal object`

            The session encountered a terminal error and will transition to `terminated` state.

      - `BetaManagedAgentsCompactionLimitReachedErrorObject object`

        The turn stopped because the context was compacted the maximum number of times in a row without the model producing a message or a tool call, not because a request failed. The thread goes idle with `stop_reason: retries_exhausted` (a child thread then terminates); the next `user.message` starts a new turn. If the session has `async_tools` enabled, the thread can stay `running` first. It can also go idle with `requires_action`, without terminating, if a tool call still waits on the client.

        - `type: "compaction_limit_reached_error"`

        - `message: string`

          Human-readable error description.

        - `retry_status: BetaManagedAgentsRetryStatusRetrying or BetaManagedAgentsRetryStatusExhausted or BetaManagedAgentsRetryStatusTerminal`

          What the client should do next.

          - `BetaManagedAgentsRetryStatusRetrying object`

            The server is retrying automatically. Client should wait; the same error type may fire again as retrying, then once as exhausted when the retry budget runs out.

          - `BetaManagedAgentsRetryStatusExhausted object`

            This turn is dead and the session returns to idle. Client may send a new prompt. User messages that the agent has not yet read stay queued for a later turn. If the session has `async_tools` enabled, it can stay `running` with no time limit. The client can send a new prompt before it goes idle, which can end open tool calls. It can also go idle with `requires_action` if a tool call still waits on the client.

          - `BetaManagedAgentsRetryStatusTerminal object`

            The session encountered a terminal error and will transition to `terminated` state.

      - `BetaManagedAgentsS3AccessDeniedErrorObject object`

        S3 refused the sandbox's execution role, or the bucket does not belong to the account that created the session. No tool runs in the sandbox until it starts successfully.

        - `type: "s3_access_denied_error"`

        - `message: string`

          Human-readable error description.

        - `path: string or null`

          The `mount_path` of the entry that failed. Null when it could not be identified.

        - `retry_status: BetaManagedAgentsRetryStatusRetrying or BetaManagedAgentsRetryStatusExhausted or BetaManagedAgentsRetryStatusTerminal`

          What the client should do next. Always `exhausted`. Fix the cause before trying again. This error can end a running turn with the stop reason `retries_exhausted`. To retry, send a new message, which tries the mounts and copies again. Messages the session already accepted are kept, so do not send them again. If the session is already idle, it keeps its stop reason, and no `session.status_idle` event follows.

          - `BetaManagedAgentsRetryStatusRetrying object`

            The server is retrying automatically. Client should wait; the same error type may fire again as retrying, then once as exhausted when the retry budget runs out.

          - `BetaManagedAgentsRetryStatusExhausted object`

            This turn is dead and the session returns to idle. Client may send a new prompt. User messages that the agent has not yet read stay queued for a later turn. If the session has `async_tools` enabled, it can stay `running` with no time limit. The client can send a new prompt before it goes idle, which can end open tool calls. It can also go idle with `requires_action` if a tool call still waits on the client.

          - `BetaManagedAgentsRetryStatusTerminal object`

            The session encountered a terminal error and will transition to `terminated` state.

      - `BetaManagedAgentsS3NotFoundErrorObject object`

        The bucket of a mount, or the object of a copy, does not exist. No tool runs in the sandbox until it starts successfully.

        - `type: "s3_not_found_error"`

        - `message: string`

          Human-readable error description.

        - `path: string or null`

          The `mount_path` of the entry that failed. Null when it could not be identified.

        - `retry_status: BetaManagedAgentsRetryStatusRetrying or BetaManagedAgentsRetryStatusExhausted or BetaManagedAgentsRetryStatusTerminal`

          What the client should do next. Always `exhausted`. Fix the cause before trying again. This error can end a running turn with the stop reason `retries_exhausted`. To retry, send a new message, which tries the mounts and copies again. Messages the session already accepted are kept, so do not send them again. If the session is already idle, it keeps its stop reason, and no `session.status_idle` event follows.

          - `BetaManagedAgentsRetryStatusRetrying object`

            The server is retrying automatically. Client should wait; the same error type may fire again as retrying, then once as exhausted when the retry budget runs out.

          - `BetaManagedAgentsRetryStatusExhausted object`

            This turn is dead and the session returns to idle. Client may send a new prompt. User messages that the agent has not yet read stay queued for a later turn. If the session has `async_tools` enabled, it can stay `running` with no time limit. The client can send a new prompt before it goes idle, which can end open tool calls. It can also go idle with `requires_action` if a tool call still waits on the client.

          - `BetaManagedAgentsRetryStatusTerminal object`

            The session encountered a terminal error and will transition to `terminated` state.

      - `BetaManagedAgentsS3MountErrorObject object`

        A mount failed, and no more specific error type describes the cause. It can also be sent, with a null `path`, when the sandbox is not ready in time. No tool runs in the sandbox until it starts successfully.

        - `type: "s3_mount_error"`

        - `message: string`

          Human-readable error description.

        - `path: string or null`

          The `mount_path` of the entry that failed. Null when it could not be identified.

        - `retry_status: BetaManagedAgentsRetryStatusRetrying or BetaManagedAgentsRetryStatusExhausted or BetaManagedAgentsRetryStatusTerminal`

          What the client should do next. Always `exhausted`. Fix the cause, if there is one, before trying again. This error can end a running turn with the stop reason `retries_exhausted`. To retry, send a new message, which tries the mounts and copies again. Messages the session already accepted are kept, so do not send them again. If the session is already idle, it keeps its stop reason, and no `session.status_idle` event follows. If the sandbox stopped while a tool call was running and the retry fails too, create a new session.

          - `BetaManagedAgentsRetryStatusRetrying object`

            The server is retrying automatically. Client should wait; the same error type may fire again as retrying, then once as exhausted when the retry budget runs out.

          - `BetaManagedAgentsRetryStatusExhausted object`

            This turn is dead and the session returns to idle. Client may send a new prompt. User messages that the agent has not yet read stay queued for a later turn. If the session has `async_tools` enabled, it can stay `running` with no time limit. The client can send a new prompt before it goes idle, which can end open tool calls. It can also go idle with `requires_action` if a tool call still waits on the client.

          - `BetaManagedAgentsRetryStatusTerminal object`

            The session encountered a terminal error and will transition to `terminated` state.

      - `BetaManagedAgentsS3CopyErrorObject object`

        A copy failed, and no more specific error type describes the cause. An object over the `s3_object` size limits is one such cause. No tool runs in the sandbox until it starts successfully.

        - `type: "s3_copy_error"`

        - `message: string`

          Human-readable error description.

        - `path: string or null`

          The `mount_path` of the entry that failed. Null when it could not be identified.

        - `retry_status: BetaManagedAgentsRetryStatusRetrying or BetaManagedAgentsRetryStatusExhausted or BetaManagedAgentsRetryStatusTerminal`

          What the client should do next. Always `exhausted`. Fix the cause before trying again. This error can end a running turn with the stop reason `retries_exhausted`. To retry, send a new message, which tries the mounts and copies again. Messages the session already accepted are kept, so do not send them again. If the session is already idle, it keeps its stop reason, and no `session.status_idle` event follows.

          - `BetaManagedAgentsRetryStatusRetrying object`

            The server is retrying automatically. Client should wait; the same error type may fire again as retrying, then once as exhausted when the retry budget runs out.

          - `BetaManagedAgentsRetryStatusExhausted object`

            This turn is dead and the session returns to idle. Client may send a new prompt. User messages that the agent has not yet read stay queued for a later turn. If the session has `async_tools` enabled, it can stay `running` with no time limit. The client can send a new prompt before it goes idle, which can end open tool calls. It can also go idle with `requires_action` if a tool call still waits on the client.

          - `BetaManagedAgentsRetryStatusTerminal object`

            The session encountered a terminal error and will transition to `terminated` state.

      - `BetaManagedAgentsMountPathConflictErrorObject object`

        The `mount_path` of an `s3_mount` or `s3_object` is at, above, or under a mount the sandbox already holds. An `s3_object` under storage kept for this session alone, such as AgentCore session storage, is not a conflict. A retry cannot clear the conflict: create a new session with another path, or change the sandbox.

        - `type: "mount_path_conflict_error"`

        - `message: string`

          Human-readable error description.

        - `path: string or null`

          The `mount_path` of the entry that failed. Null when it could not be identified.

        - `retry_status: BetaManagedAgentsRetryStatusRetrying or BetaManagedAgentsRetryStatusExhausted or BetaManagedAgentsRetryStatusTerminal`

          What the client should do next. Always `exhausted`. Create a new session with another path, or change the sandbox. This error can end a running turn with the stop reason `retries_exhausted`. If the session is already idle, it keeps its stop reason, and no `session.status_idle` event follows.

          - `BetaManagedAgentsRetryStatusRetrying object`

            The server is retrying automatically. Client should wait; the same error type may fire again as retrying, then once as exhausted when the retry budget runs out.

          - `BetaManagedAgentsRetryStatusExhausted object`

            This turn is dead and the session returns to idle. Client may send a new prompt. User messages that the agent has not yet read stay queued for a later turn. If the session has `async_tools` enabled, it can stay `running` with no time limit. The client can send a new prompt before it goes idle, which can end open tool calls. It can also go idle with `requires_action` if a tool call still waits on the client.

          - `BetaManagedAgentsRetryStatusTerminal object`

            The session encountered a terminal error and will transition to `terminated` state.

      - `BetaManagedAgentsWorkingDirectoryErrorObject object`

        `working_directory` does not exist, and the user the session's tools run as may not create it. A retry cannot clear it: create a new session with another path, or change the sandbox.

        - `type: "working_directory_error"`

        - `message: string`

          Human-readable error description.

        - `path: string or null`

          The session's `working_directory`. Null when it could not be identified.

        - `retry_status: BetaManagedAgentsRetryStatusRetrying or BetaManagedAgentsRetryStatusExhausted or BetaManagedAgentsRetryStatusTerminal`

          What the client should do next. Always `exhausted`. Create a new session with another path, or change the sandbox. This error can end a running turn with the stop reason `retries_exhausted`. If the session is already idle, it keeps its stop reason, and no `session.status_idle` event follows.

          - `BetaManagedAgentsRetryStatusRetrying object`

            The server is retrying automatically. Client should wait; the same error type may fire again as retrying, then once as exhausted when the retry budget runs out.

          - `BetaManagedAgentsRetryStatusExhausted object`

            This turn is dead and the session returns to idle. Client may send a new prompt. User messages that the agent has not yet read stay queued for a later turn. If the session has `async_tools` enabled, it can stay `running` with no time limit. The client can send a new prompt before it goes idle, which can end open tool calls. It can also go idle with `requires_action` if a tool call still waits on the client.

          - `BetaManagedAgentsRetryStatusTerminal object`

            The session encountered a terminal error and will transition to `terminated` state.

    - `processed_at: string`

      Timestamp when the error occurred.

      format: date-time

  - `BetaManagedAgentsSessionStatusRescheduledEvent object`

    Indicates the session is recovering from an error state and is rescheduled for execution.

    - `type: "session.status_rescheduled"`

    - `id: string`

      Unique identifier for this event.

    - `processed_at: string`

      Timestamp of status change.

      format: date-time

  - `BetaManagedAgentsSessionStatusRunningEvent object`

    Indicates the session is actively running and the agent is working.

    - `type: "session.status_running"`

    - `id: string`

      Unique identifier for this event.

    - `processed_at: string`

      Timestamp of status change.

      format: date-time

  - `BetaManagedAgentsSessionStatusIdleEvent object`

    Indicates the agent has paused and is awaiting user input.

    - `type: "session.status_idle"`

    - `id: string`

      Unique identifier for this event.

    - `processed_at: string`

      Timestamp of status change.

      format: date-time

    - `stop_details: BetaManagedAgentsSessionRefusalStopDetails or null`

      Structured information about why the session stopped. `null` when there is nothing more to report.

      - `type: "refusal"`

      - `category: "cyber" or "bio" or "frontier_llm" or 3 more or null`

        The policy category that triggered the refusal, or `null` when there is no named category. New values can be added over time.

        - `"cyber"`

        - `"bio"`

        - `"frontier_llm"`

        - `"reasoning_extraction"`

        - `"general_harms"`

        - `"cryptanalysis"`

      - `explanation: string or null`

        Human-readable explanation of the refusal, or `null` when none is available. The wording can change, so do not parse it.

    - `stop_reason: BetaManagedAgentsSessionEndTurn or BetaManagedAgentsSessionRequiresAction or BetaManagedAgentsSessionRetriesExhausted or 2 more`

      - `BetaManagedAgentsSessionEndTurn object`

        The agent completed its turn naturally and is ready for the next user message.

        - `type: "end_turn"`

      - `BetaManagedAgentsSessionRequiresAction object`

        The agent is idle waiting on one or more blocking user-input events (tool confirmation, custom tool result, etc.). Resolving all of them transitions the session back to running. If the session has `async_tools` enabled, it can also go back to running after some of them are resolved, after an accepted `user.message`, or with no input from the client.

        - `type: "requires_action"`

        - `event_ids: array of string`

          The ids of events the agent is blocked on. Resolving fewer than all re-emits `session.status_idle` with the remainder. If the session has `async_tools` enabled, it can go to `running` first, and the next idle event can list other ids. Several idle events can list the same id, so execute each call only once.

      - `BetaManagedAgentsSessionRetriesExhausted object`

        The turn ended because repeated errors exhausted the retry budget or an error escalated to `retry_status: 'exhausted'`.

        - `type: "retries_exhausted"`

      - `BetaManagedAgentsSessionBudgetReached object`

        The agent stopped because the session's tracked list cost reached its budget, or because its usage includes a model with no list price (which the budget cannot measure). Raise the budget to continue — or, if raising is rejected because a model has no list price, remove the budget.

        - `type: "budget_reached"`

      - `BetaManagedAgentsSessionRefusal object`

        The turn ended because the model's response was refused, for example by a safety classifier.

        - `type: "refusal"`

  - `BetaManagedAgentsSessionStatusTerminatedEvent object`

    Indicates the session has terminated, either due to an error or completion.

    - `type: "session.status_terminated"`

    - `id: string`

      Unique identifier for this event.

    - `processed_at: string`

      Timestamp of status change.

      format: date-time

  - `BetaManagedAgentsSessionThreadCreatedEvent object`

    Emitted when a child thread is created. Written to the parent thread's output stream so clients observing the session see child creation.

    - `type: "session.thread_created"`

    - `id: string`

      Unique identifier for this event.

    - `agent_name: string`

      Name of the callable agent the thread runs.

    - `processed_at: string`

      Timestamp when the thread was created.

      format: date-time

    - `session_thread_id: string`

      Public `sthr_` ID of the newly created thread.

    - `workflow_run_id: string or null`

      Identifier of the workflow run that created the thread, or `null` for any other thread.

  - `BetaManagedAgentsSessionThreadStatusRunningEvent object`

    A session thread has begun executing. Emitted on the thread's own stream and cross-posted to the primary stream for child threads.

    - `type: "session.thread_status_running"`

    - `id: string`

      Unique identifier for this event.

    - `agent_name: string`

      Name of the agent the thread runs.

    - `processed_at: string`

      Timestamp of the status transition.

      format: date-time

    - `session_thread_id: string`

      Public sthr_ ID of the thread that started running.

  - `BetaManagedAgentsSessionThreadStatusIdleEvent object`

    A session thread has yielded and is awaiting input. Emitted on the thread's own stream and cross-posted to the primary stream for child threads.

    - `type: "session.thread_status_idle"`

    - `id: string`

      Unique identifier for this event.

    - `agent_name: string`

      Name of the agent the thread runs.

    - `processed_at: string`

      Timestamp of the status transition.

      format: date-time

    - `session_thread_id: string`

      Public sthr_ ID of the thread that went idle.

    - `stop_details: BetaManagedAgentsSessionRefusalStopDetails or null`

      Structured information about why the thread stopped. `null` when there is nothing more to report.

    - `stop_reason: BetaManagedAgentsSessionEndTurn or BetaManagedAgentsSessionRequiresAction or BetaManagedAgentsSessionRetriesExhausted or 2 more`

      - `BetaManagedAgentsSessionEndTurn object`

        The agent completed its turn naturally and is ready for the next user message.

      - `BetaManagedAgentsSessionRequiresAction object`

        The agent is idle waiting on one or more blocking user-input events (tool confirmation, custom tool result, etc.). Resolving all of them transitions the session back to running. If the session has `async_tools` enabled, it can also go back to running after some of them are resolved, after an accepted `user.message`, or with no input from the client.

      - `BetaManagedAgentsSessionRetriesExhausted object`

        The turn ended because repeated errors exhausted the retry budget or an error escalated to `retry_status: 'exhausted'`.

      - `BetaManagedAgentsSessionBudgetReached object`

        The agent stopped because the session's tracked list cost reached its budget, or because its usage includes a model with no list price (which the budget cannot measure). Raise the budget to continue — or, if raising is rejected because a model has no list price, remove the budget.

      - `BetaManagedAgentsSessionRefusal object`

        The turn ended because the model's response was refused, for example by a safety classifier.

  - `BetaManagedAgentsSessionThreadStatusTerminatedEvent object`

    A session thread has terminated and will accept no further input. Emitted on the thread's own stream and cross-posted to the primary stream for child threads.

    - `type: "session.thread_status_terminated"`

    - `id: string`

      Unique identifier for this event.

    - `agent_name: string`

      Name of the agent the thread runs.

    - `processed_at: string`

      Timestamp of the status transition.

      format: date-time

    - `session_thread_id: string`

      Public sthr_ ID of the thread that terminated.

  - `BetaManagedAgentsSessionThreadStatusRescheduledEvent object`

    A session thread hit a transient error and is retrying automatically. Emitted on the thread's own stream and cross-posted to the primary stream for child threads.

    - `type: "session.thread_status_rescheduled"`

    - `id: string`

      Unique identifier for this event.

    - `agent_name: string`

      Name of the agent the thread runs.

    - `processed_at: string`

      Timestamp of the status transition.

      format: date-time

    - `session_thread_id: string`

      Public sthr_ ID of the thread that is retrying.

  - `BetaManagedAgentsBedrockSessionUpdatedEvent object`

    Emitted when a session update changed at least one field. The new configuration applies from the next turn.

    - `type: "session.updated"`

    - `id: string`

      Unique identifier for this event.

      pattern: ^sevt_(local_)?01[1-9A-HJ-NP-Za-km-z]{22}$

    - `processed_at: string`

      Timestamp when the update was applied.

      format: date-time

    - `sent_by: BetaManagedAgentsCallerIdentity or null`

      The caller that made the update. Null when none was recorded.

    - `agent: optional BetaManagedAgentsBedrockSessionAgent`

      The session's effective agent configuration after the update. Present only when the update changed `agent` (tools or mcp_servers); when present it is the full materialised snapshot, not a diff.

      - `type: "agent"`

      - `id: string`

        Unique identifier of the agent.

      - `description: string or null`

        Description of what the agent does. Null if unset.

      - `mcp_servers: array of BetaManagedAgentsGatewayMCPServer`

        MCP servers the agent connects to.

        - `BetaManagedAgentsAWSAgentCoreGatewayMCPServer object`

          MCP server connection through an Amazon Bedrock AgentCore gateway as returned in API responses.

          - `type: "aws_agentcore_gateway"`

          - `gateway_arn: string`

            ARN of the gateway.

          - `name: string`

            Unique name of this server, referenced by mcp_toolset configurations.

      - `model: BetaManagedAgentsModelConfig`

        Model the agent uses.

        - `id: BetaManagedAgentsModel`

          The model that will power your agent.

          See [models](https://docs.anthropic.com/en/docs/models-overview) for additional details and options.

          - `"claude-opus-5-6"`

            Powerful intelligence for coding, knowledge work, and long-running agents

          - `"claude-sonnet-5-6"`

            Efficient model for coding and agents

          - `"claude-fable-5-2"`

            Built for the most ambitious work in coding, enterprise workflows, and the sciences

          - `"claude-haiku-5-5"`

            Fastest model for high-volume, real-time tasks

          - `"claude-sonnet-5-5"`

            Efficient model for coding and agents

          - `"claude-opus-5-5"`

            Powerful intelligence for coding, knowledge work, and long-running agents

          - `"claude-fable-5-1"`

            Frontier intelligence for ambitious tasks across coding, scientific discovery, and enterprise workflows

          - `"claude-sonnet-5"`

            Efficient model for coding and agents

          - `"claude-fable-5"`

            Next generation of intelligence for the hardest knowledge work and coding problems

          - `"claude-opus-5"`

            Powerful intelligence for long-running agents and coding

          - `"claude-opus-4-8"`

            Powerful intelligence for long-running agents and coding

          - `"claude-opus-4-7"`

            Powerful intelligence for long-running agents and coding

          - `"claude-opus-4-6"`

            Powerful intelligence for long-running agents and coding

          - `"claude-sonnet-4-6"`

            Best combination of speed and intelligence

          - `"claude-haiku-4-5"`

          - `"claude-haiku-4-5-20251001"`

          - `"claude-opus-4-5"`

            **Deprecated**: Will reach end-of-life on January 22, 2027. Please migrate to claude-opus-5-5. Visit https://docs.anthropic.com/en/docs/resources/model-deprecations for more information.

            Powerful intelligence for long-running agents and coding

          - `"claude-opus-4-5-20251101"`

            **Deprecated**: Will reach end-of-life on January 22, 2027. Please migrate to claude-opus-5-5. Visit https://docs.anthropic.com/en/docs/resources/model-deprecations for more information.

            Powerful intelligence for long-running agents and coding

          - `string`

        - `effort: optional BetaManagedAgentsEffortLow or BetaManagedAgentsEffortMedium or BetaManagedAgentsEffortHigh or 2 more`

          How hard Claude works on each inference call. One of `low`, `medium`, `high`, `xhigh`, `max`. Always present; resolved to the per-model default at save time when not supplied.

          - `BetaManagedAgentsEffortLow object`

            Low effort. Favors latency over reasoning depth.

            - `type: "low"`

          - `BetaManagedAgentsEffortMedium object`

            Medium effort. Balances latency and reasoning depth.

            - `type: "medium"`

          - `BetaManagedAgentsEffortHigh object`

            High effort. Favors reasoning depth.

            - `type: "high"`

          - `BetaManagedAgentsEffortXHigh object`

            Extra-high effort. Not all models accept this level.

            - `type: "xhigh"`

          - `BetaManagedAgentsEffortMax object`

            Maximum effort. Favors reasoning depth over latency.

            - `type: "max"`

        - `inference_geo: optional string`

          Geographic region for model inference. When unset, requests fall through to the workspace's default_inference_geo.

        - `speed: optional "standard" or "fast"`

          Inference speed mode. `fast` provides significantly faster output token generation at premium pricing. Defaults to `standard`. Not all models support `fast`; invalid combinations are rejected at create time.

          - `"standard"`

          - `"fast"`

      - `multiagent: BetaManagedAgentsBedrockSessionMultiagent or null`

        Resolved multiagent orchestration configuration. Null when the agent is single-threaded.

        - `BetaManagedAgentsBedrockSessionMultiagentCoordinator object`

          Resolved coordinator topology with full agent definitions for each roster member.

          - `type: "coordinator"`

          - `agents: array of BetaManagedAgentsBedrockSessionRosterEntry`

            Full `agent` definitions the coordinator may spawn as session threads.

            - `BetaManagedAgentsBedrockSessionThreadAgent object`

              Resolved `agent` definition for a single `session_thread` on Amazon Bedrock. Snapshot of the agent at thread creation time. The multiagent roster is not repeated here; read it from the session's `agent`.

              - `type: "agent"`

              - `id: string`

                Unique identifier of the agent.

              - `description: string or null`

                Description of what the agent does. Null if unset.

              - `mcp_servers: array of BetaManagedAgentsGatewayMCPServer`

                MCP servers the agent connects to.

                - `BetaManagedAgentsAWSAgentCoreGatewayMCPServer object`

                  MCP server connection through an Amazon Bedrock AgentCore gateway as returned in API responses.

              - `model: BetaManagedAgentsModelConfig`

                Model the agent uses.

              - `name: string`

                Human-readable name of the agent.

              - `skills: array of BetaManagedAgentsSandboxSkill`

                Folders of skills available to the agent, with `{session_id}` filled in.

                - `BetaManagedAgentsSandboxPathSkill object`

                  A folder in the session's sandbox that contains skills, as returned in API responses.

                  - `type: "sandbox_path"`

                  - `path: string`

                    Absolute path of the folder.

                - `BetaManagedAgentsS3MountSkill object`

                  An S3 folder that contains skills, as returned in API responses.

                  - `type: "s3_mount"`

                  - `mount_path: string`

                    Where the folder is mounted in the sandbox.

                  - `region: string`

                    AWS Region of the bucket.

                  - `s3_uri: string`

                    The S3 folder, with exactly one trailing `/`. `{session_id}` is returned as written.

              - `system: string or null`

                System prompt. Null if unset.

              - `tools: array of BetaManagedAgentsBedrockAgentTool`

                Tool configurations available to the agent.

                - `BetaManagedAgentsAgentToolset20260401 object`

                  - `type: "agent_toolset_20260401"`

                  - `configs: array of BetaManagedAgentsAgentToolConfig`

                    - `BetaManagedAgentsBashToolConfig object`

                      Configuration for the bash tool.

                      - `type: "bash"`

                      - `enabled: boolean`

                      - `name: "bash"`

                      - `permission_policy: BetaManagedAgentsAlwaysAllowPolicy or BetaManagedAgentsAlwaysAskPolicy or BetaManagedAgentsAutoPolicy`

                        Permission policy for tool execution.

                        - `BetaManagedAgentsAlwaysAllowPolicy object`

                          Tool calls are automatically approved without user confirmation.

                          - `type: "always_allow"`

                        - `BetaManagedAgentsAlwaysAskPolicy object`

                          Tool calls require user confirmation before execution.

                          - `type: "always_ask"`

                        - `BetaManagedAgentsAutoPolicy object`

                          The server decides each tool call individually: it judges, from the tool, its input, and the session content so far, whether the call is safe to execute or high-risk, and evaluates it to allow when judged safe and to deny when judged high-risk. A call the server cannot reach a judgement on evaluates to ask, or for some causes to deny, for example when the organization is out of credits or has reached a spend limit.

                          - `type: "auto"`

                    - `BetaManagedAgentsEditToolConfig object`

                      Configuration for the edit tool.

                      - `type: "edit"`

                      - `enabled: boolean`

                      - `name: "edit"`

                      - `permission_policy: BetaManagedAgentsAlwaysAllowPolicy or BetaManagedAgentsAlwaysAskPolicy or BetaManagedAgentsAutoPolicy`

                        Permission policy for tool execution.

                        - `BetaManagedAgentsAlwaysAllowPolicy object`

                          Tool calls are automatically approved without user confirmation.

                        - `BetaManagedAgentsAlwaysAskPolicy object`

                          Tool calls require user confirmation before execution.

                        - `BetaManagedAgentsAutoPolicy object`

                          The server decides each tool call individually: it judges, from the tool, its input, and the session content so far, whether the call is safe to execute or high-risk, and evaluates it to allow when judged safe and to deny when judged high-risk. A call the server cannot reach a judgement on evaluates to ask, or for some causes to deny, for example when the organization is out of credits or has reached a spend limit.

                    - `BetaManagedAgentsReadToolConfig object`

                      Configuration for the read tool.

                      - `type: "read"`

                      - `enabled: boolean`

                      - `name: "read"`

                      - `permission_policy: BetaManagedAgentsAlwaysAllowPolicy or BetaManagedAgentsAlwaysAskPolicy or BetaManagedAgentsAutoPolicy`

                        Permission policy for tool execution.

                        - `BetaManagedAgentsAlwaysAllowPolicy object`

                          Tool calls are automatically approved without user confirmation.

                        - `BetaManagedAgentsAlwaysAskPolicy object`

                          Tool calls require user confirmation before execution.

                        - `BetaManagedAgentsAutoPolicy object`

                          The server decides each tool call individually: it judges, from the tool, its input, and the session content so far, whether the call is safe to execute or high-risk, and evaluates it to allow when judged safe and to deny when judged high-risk. A call the server cannot reach a judgement on evaluates to ask, or for some causes to deny, for example when the organization is out of credits or has reached a spend limit.

                    - `BetaManagedAgentsWriteToolConfig object`

                      Configuration for the write tool.

                      - `type: "write"`

                      - `enabled: boolean`

                      - `name: "write"`

                      - `permission_policy: BetaManagedAgentsAlwaysAllowPolicy or BetaManagedAgentsAlwaysAskPolicy or BetaManagedAgentsAutoPolicy`

                        Permission policy for tool execution.

                        - `BetaManagedAgentsAlwaysAllowPolicy object`

                          Tool calls are automatically approved without user confirmation.

                        - `BetaManagedAgentsAlwaysAskPolicy object`

                          Tool calls require user confirmation before execution.

                        - `BetaManagedAgentsAutoPolicy object`

                          The server decides each tool call individually: it judges, from the tool, its input, and the session content so far, whether the call is safe to execute or high-risk, and evaluates it to allow when judged safe and to deny when judged high-risk. A call the server cannot reach a judgement on evaluates to ask, or for some causes to deny, for example when the organization is out of credits or has reached a spend limit.

                    - `BetaManagedAgentsGlobToolConfig object`

                      Configuration for the glob tool.

                      - `type: "glob"`

                      - `enabled: boolean`

                      - `name: "glob"`

                      - `permission_policy: BetaManagedAgentsAlwaysAllowPolicy or BetaManagedAgentsAlwaysAskPolicy or BetaManagedAgentsAutoPolicy`

                        Permission policy for tool execution.

                        - `BetaManagedAgentsAlwaysAllowPolicy object`

                          Tool calls are automatically approved without user confirmation.

                        - `BetaManagedAgentsAlwaysAskPolicy object`

                          Tool calls require user confirmation before execution.

                        - `BetaManagedAgentsAutoPolicy object`

                          The server decides each tool call individually: it judges, from the tool, its input, and the session content so far, whether the call is safe to execute or high-risk, and evaluates it to allow when judged safe and to deny when judged high-risk. A call the server cannot reach a judgement on evaluates to ask, or for some causes to deny, for example when the organization is out of credits or has reached a spend limit.

                    - `BetaManagedAgentsGrepToolConfig object`

                      Configuration for the grep tool.

                      - `type: "grep"`

                      - `enabled: boolean`

                      - `name: "grep"`

                      - `permission_policy: BetaManagedAgentsAlwaysAllowPolicy or BetaManagedAgentsAlwaysAskPolicy or BetaManagedAgentsAutoPolicy`

                        Permission policy for tool execution.

                        - `BetaManagedAgentsAlwaysAllowPolicy object`

                          Tool calls are automatically approved without user confirmation.

                        - `BetaManagedAgentsAlwaysAskPolicy object`

                          Tool calls require user confirmation before execution.

                        - `BetaManagedAgentsAutoPolicy object`

                          The server decides each tool call individually: it judges, from the tool, its input, and the session content so far, whether the call is safe to execute or high-risk, and evaluates it to allow when judged safe and to deny when judged high-risk. A call the server cannot reach a judgement on evaluates to ask, or for some causes to deny, for example when the organization is out of credits or has reached a spend limit.

                    - `BetaManagedAgentsWebFetchToolConfig object`

                      Configuration for the web_fetch tool.

                      - `type: "web_fetch"`

                      - `enabled: boolean`

                      - `name: "web_fetch"`

                      - `permission_policy: BetaManagedAgentsAlwaysAllowPolicy or BetaManagedAgentsAlwaysAskPolicy or BetaManagedAgentsAutoPolicy`

                        Permission policy for tool execution.

                        - `BetaManagedAgentsAlwaysAllowPolicy object`

                          Tool calls are automatically approved without user confirmation.

                        - `BetaManagedAgentsAlwaysAskPolicy object`

                          Tool calls require user confirmation before execution.

                        - `BetaManagedAgentsAutoPolicy object`

                          The server decides each tool call individually: it judges, from the tool, its input, and the session content so far, whether the call is safe to execute or high-risk, and evaluates it to allow when judged safe and to deny when judged high-risk. A call the server cannot reach a judgement on evaluates to ask, or for some causes to deny, for example when the organization is out of credits or has reached a spend limit.

                      - `url_sources: BetaManagedAgentsWebFetchURLSources or null`

                        Which sources contribute URLs the tool may fetch, always in the object form. Null when not set, which allows every source.

                        - `client_tool_results: BetaManagedAgentsWebFetchURLSourceToolFilter or null`

                          Which custom tools' results contribute URLs that may be fetched. Null when not set, which allows every custom tool's results.

                          - `BetaManagedAgentsWebFetchURLSourceAll object`

                            Every URL from this source may be fetched. This is the default.

                            - `type: "all"`

                          - `BetaManagedAgentsWebFetchURLSourceNone object`

                            This source contributes no URLs that may be fetched.

                            - `type: "none"`

                          - `BetaManagedAgentsWebFetchURLSourceOnly object`

                            Only the named tools' results contribute URLs that may be fetched.

                            - `type: "only"`

                            - `tools: array of BetaManagedAgentsWebFetchURLSourceToolReference`

                              The tools whose results contribute. Between 1 and 128 entries, each with a different name. An empty list is rejected; use "none" to allow no tool's results.

                              - `type: "tool_reference"`

                                Must be "tool_reference".

                              - `name: string`

                                Name of the tool. Compared exactly, so upper and lower case letters are different.

                                minLength: 1, maxLength: 128

                          - `BetaManagedAgentsWebFetchURLSourceExcept object`

                            Every tool's results contribute URLs that may be fetched, except the named tools' results.

                            - `type: "except"`

                            - `tools: array of BetaManagedAgentsWebFetchURLSourceToolReference`

                              The tools whose results do not contribute. Between 1 and 128 entries, each with a different name. An empty list is rejected; use "all" to leave out no tool's results.

                              - `type: "tool_reference"`

                                Must be "tool_reference".

                              - `name: string`

                                Name of the tool. Compared exactly, so upper and lower case letters are different.

                                minLength: 1, maxLength: 128

                        - `server_tool_results: BetaManagedAgentsWebFetchURLSourceToolFilter or null`

                          Which of the web_search and web_fetch tools' results contribute URLs that may be fetched. Null when not set, which allows both.

                        - `user_input: BetaManagedAgentsWebFetchURLSourceUserInput or null`

                          Whether URLs in the text of user messages may be fetched. Null when not set, which allows them.

                          - `BetaManagedAgentsWebFetchURLSourceAll object`

                            Every URL from this source may be fetched. This is the default.

                          - `BetaManagedAgentsWebFetchURLSourceNone object`

                            This source contributes no URLs that may be fetched.

                      - `allowed_domains: optional array of string`

                      - `blocked_domains: optional array of string`

                      - `max_content_tokens: optional number or null`

                        format: int32

                    - `BetaManagedAgentsWebSearchToolConfig object`

                      Configuration for the web_search tool.

                      - `type: "web_search"`

                      - `enabled: boolean`

                      - `name: "web_search"`

                      - `permission_policy: BetaManagedAgentsAlwaysAllowPolicy or BetaManagedAgentsAlwaysAskPolicy or BetaManagedAgentsAutoPolicy`

                        Permission policy for tool execution.

                        - `BetaManagedAgentsAlwaysAllowPolicy object`

                          Tool calls are automatically approved without user confirmation.

                        - `BetaManagedAgentsAlwaysAskPolicy object`

                          Tool calls require user confirmation before execution.

                        - `BetaManagedAgentsAutoPolicy object`

                          The server decides each tool call individually: it judges, from the tool, its input, and the session content so far, whether the call is safe to execute or high-risk, and evaluates it to allow when judged safe and to deny when judged high-risk. A call the server cannot reach a judgement on evaluates to ask, or for some causes to deny, for example when the organization is out of credits or has reached a spend limit.

                      - `allowed_domains: optional array of string`

                      - `blocked_domains: optional array of string`

                      - `user_location: optional BetaManagedAgentsUserLocation or null`

                        Approximate user location for search result localization.

                        - `type: "approximate"`

                          Location precision. Only "approximate" is supported.

                        - `city: optional string or null`

                          City name.

                          minLength: 1, maxLength: 255

                        - `country: optional string or null`

                          Two-letter ISO 3166-1 country code, uppercase.

                          pattern: ^[A-Z]{2}$

                        - `region: optional string or null`

                          Region or state name.

                          minLength: 1, maxLength: 255

                        - `timezone: optional string or null`

                          IANA timezone identifier, e.g. "America/Los_Angeles".

                          minLength: 1, maxLength: 255

                  - `default_config: BetaManagedAgentsAgentToolsetDefaultConfig`

                    Resolved default configuration for agent tools.

                    - `enabled: boolean`

                    - `permission_policy: BetaManagedAgentsAlwaysAllowPolicy or BetaManagedAgentsAlwaysAskPolicy or BetaManagedAgentsAutoPolicy`

                      Permission policy for tool execution.

                      - `BetaManagedAgentsAlwaysAllowPolicy object`

                        Tool calls are automatically approved without user confirmation.

                      - `BetaManagedAgentsAlwaysAskPolicy object`

                        Tool calls require user confirmation before execution.

                      - `BetaManagedAgentsAutoPolicy object`

                        The server decides each tool call individually: it judges, from the tool, its input, and the session content so far, whether the call is safe to execute or high-risk, and evaluates it to allow when judged safe and to deny when judged high-risk. A call the server cannot reach a judgement on evaluates to ask, or for some causes to deny, for example when the organization is out of credits or has reached a spend limit.

                - `BetaManagedAgentsMCPToolset object`

                  - `type: "mcp_toolset"`

                  - `configs: array of BetaManagedAgentsMCPToolConfig`

                    - `enabled: boolean`

                    - `name: string`

                    - `permission_policy: BetaManagedAgentsAlwaysAllowPolicy or BetaManagedAgentsAlwaysAskPolicy or BetaManagedAgentsAutoPolicy`

                      Permission policy for tool execution.

                      - `BetaManagedAgentsAlwaysAllowPolicy object`

                        Tool calls are automatically approved without user confirmation.

                      - `BetaManagedAgentsAlwaysAskPolicy object`

                        Tool calls require user confirmation before execution.

                      - `BetaManagedAgentsAutoPolicy object`

                        The server decides each tool call individually: it judges, from the tool, its input, and the session content so far, whether the call is safe to execute or high-risk, and evaluates it to allow when judged safe and to deny when judged high-risk. A call the server cannot reach a judgement on evaluates to ask, or for some causes to deny, for example when the organization is out of credits or has reached a spend limit.

                  - `default_config: BetaManagedAgentsMCPToolsetDefaultConfig`

                    Resolved default configuration for all tools from an MCP server.

                    - `enabled: boolean`

                    - `permission_policy: BetaManagedAgentsAlwaysAllowPolicy or BetaManagedAgentsAlwaysAskPolicy or BetaManagedAgentsAutoPolicy`

                      Permission policy for tool execution.

                      - `BetaManagedAgentsAlwaysAllowPolicy object`

                        Tool calls are automatically approved without user confirmation.

                      - `BetaManagedAgentsAlwaysAskPolicy object`

                        Tool calls require user confirmation before execution.

                      - `BetaManagedAgentsAutoPolicy object`

                        The server decides each tool call individually: it judges, from the tool, its input, and the session content so far, whether the call is safe to execute or high-risk, and evaluates it to allow when judged safe and to deny when judged high-risk. A call the server cannot reach a judgement on evaluates to ask, or for some causes to deny, for example when the organization is out of credits or has reached a spend limit.

                  - `mcp_server_name: string`

                - `BetaManagedAgentsCustomTool object`

                  A custom tool as returned in API responses.

                  - `type: "custom"`

                  - `description: string`

                  - `input_schema: BetaManagedAgentsCustomToolInputSchema`

                    JSON Schema for custom tool input parameters.

                    - `type: "object"`

                    - `properties: optional map[unknown] or null`

                    - `required: optional array of string or null`

                  - `name: string`

                  - `permission_policy: optional BetaManagedAgentsAlwaysAllowPolicy or BetaManagedAgentsAlwaysAskPolicy or BetaManagedAgentsAutoPolicy`

                    Permission policy for this tool. Can be absent when none was set, which means always_allow.

                    - `BetaManagedAgentsAlwaysAllowPolicy object`

                      Tool calls are automatically approved without user confirmation.

                    - `BetaManagedAgentsAlwaysAskPolicy object`

                      Tool calls require user confirmation before execution.

                    - `BetaManagedAgentsAutoPolicy object`

                      The server decides each tool call individually: it judges, from the tool, its input, and the session content so far, whether the call is safe to execute or high-risk, and evaluates it to allow when judged safe and to deny when judged high-risk. A call the server cannot reach a judgement on evaluates to ask, or for some causes to deny, for example when the organization is out of credits or has reached a spend limit.

                - `BetaManagedAgentsMemoryToolset20261030 object`

                  The memory toolset of an agent, with every default filled in.

                  - `type: "memory_toolset_20261030"`

                  - `configs: array of BetaManagedAgentsMemoryToolConfig`

                    The entries the request sent, in its order. Empty if it sent none.

                    - `type: BetaManagedAgentsMemoryToolName`

                      The same value as `name`.

                      - `"memory_list"`

                      - `"memory_read"`

                      - `"memory_search"`

                      - `"memory_write"`

                      - `"memory_str_replace"`

                      - `"memory_append"`

                      - `"memory_delete"`

                    - `enabled: boolean`

                    - `name: BetaManagedAgentsMemoryToolName`

                      Memory tool identifier. `memory_list`, `memory_read` and `memory_search` read. `memory_write`, `memory_str_replace`, `memory_append` and `memory_delete` write.

                    - `permission_policy: BetaManagedAgentsAlwaysAllowPolicy or BetaManagedAgentsAlwaysAskPolicy or BetaManagedAgentsAutoPolicy`

                      Permission policy for tool execution.

                      - `BetaManagedAgentsAlwaysAllowPolicy object`

                        Tool calls are automatically approved without user confirmation.

                      - `BetaManagedAgentsAlwaysAskPolicy object`

                        Tool calls require user confirmation before execution.

                      - `BetaManagedAgentsAutoPolicy object`

                        The server decides each tool call individually: it judges, from the tool, its input, and the session content so far, whether the call is safe to execute or high-risk, and evaluates it to allow when judged safe and to deny when judged high-risk. A call the server cannot reach a judgement on evaluates to ask, or for some causes to deny, for example when the organization is out of credits or has reached a spend limit.

                  - `default_config: BetaManagedAgentsAgentToolsetDefaultConfig`

                    Resolved default configuration for agent tools.

              - `version: number`

                Version of the agent the snapshot was taken from.

                format: int32

      - `name: string`

        Human-readable name of the agent.

      - `skills: array of BetaManagedAgentsSandboxSkill`

        Folders of skills available to the agent, with `{session_id}` filled in.

        - `BetaManagedAgentsSandboxPathSkill object`

          A folder in the session's sandbox that contains skills, as returned in API responses.

        - `BetaManagedAgentsS3MountSkill object`

          An S3 folder that contains skills, as returned in API responses.

      - `system: string or null`

        System prompt. Null if unset.

      - `tools: array of BetaManagedAgentsBedrockAgentTool`

        Tool configurations available to the agent.

        - `BetaManagedAgentsAgentToolset20260401 object`

        - `BetaManagedAgentsMCPToolset object`

        - `BetaManagedAgentsCustomTool object`

          A custom tool as returned in API responses.

        - `BetaManagedAgentsMemoryToolset20261030 object`

          The memory toolset of an agent, with every default filled in.

      - `version: number`

        Version of the agent the session was created from.

        format: int32

    - `budget: optional BetaManagedAgentsBudgetLimit or null`

      The session's budget after the update: the new budget when set or replaced, or null when the update removed it. Present only when the update changed the budget.

      - `type: "limit"`

      - `max_list_cost: BetaMonetaryAmount`

        Maximum list cost the session may accrue. List price is used regardless of any negotiated discount, so the cap fires at or before the actual charge.

        - `amount: string`

          Amount in minor units of the currency, as an integer decimal string with no leading zeros: "2500" is $25.00 and "50" is fifty cents. A string rather than a number so no float rounding is ever applied.

          maxLength: 19, pattern: ^(0|[1-9]\d*)$

        - `currency: BetaCurrency`

          Uppercase ISO-4217 currency code. `USD` is the only currency currently supported; the accepted set is closed and grows only when a new currency is priced.

    - `metadata: optional map[string]`

      The session's full metadata after the update, when this field has entries. If the field is absent or `{}`, the metadata did not change or was cleared. To get the metadata, read the session.

    - `title: optional string`

      The session's new title. Present only when the update changed it.

  - `BetaManagedAgentsSessionDeletedEvent object`

    Emitted when a session has been deleted. Terminates any active event stream — no further events will be emitted for this session.

    - `type: "session.deleted"`

    - `id: string`

      Unique identifier for this event.

    - `processed_at: string`

      Timestamp when the session was deleted.

      format: date-time

  - `BetaManagedAgentsSessionUsageEvent object`

    Periodic snapshot of the session's cumulative usage and tracked list cost.

    - `type: "session.usage"`

    - `id: string`

      Unique identifier for this event.

    - `processed_at: string`

      Timestamp when the snapshot was taken.

      format: date-time

    - `usage: BetaManagedAgentsSessionUsageSnapshot`

      The session's cumulative usage at the snapshot time.

      - `active_seconds: optional number`

        Cumulative time in seconds during which the session had at least one thread in running status. Overlapping activity from concurrent threads is counted once. This is the duration the session's runtime cost is priced on.

        format: double

      - `cache_creation: optional BetaManagedAgentsCacheCreationUsage`

        Tokens used to create prompt cache entries, broken down by cache TTL.

        - `ephemeral_1h_input_tokens: optional number`

          Tokens used to create 1-hour ephemeral cache entries.

          format: int64

        - `ephemeral_5m_input_tokens: optional number`

          Tokens used to create 5-minute ephemeral cache entries.

          format: int64

      - `cache_read_input_tokens: optional number`

        Total tokens read from prompt cache.

        format: int64

      - `input_tokens: optional number`

        Total input tokens consumed across all turns.

        format: int64

      - `list_cost: optional BetaMonetaryAmount`

        Cumulative list cost of the session across all turns, priced at public list rates.

      - `output_tokens: optional number`

        Total output tokens generated across all turns.

        format: int64

      - `server_tool_use: optional BetaManagedAgentsServerToolUsage`

        Cumulative server-executed tool usage across all turns.

        - `web_fetch_requests: optional number`

          Number of server-executed web fetch requests.

          format: int32

        - `web_search_requests: optional number`

          Number of server-executed web search requests.

          format: int32

    - `budget: optional BetaManagedAgentsBudgetLimit or null`

      The session's configured budget at the snapshot time, or null when the session has no budget.

  - `BetaManagedAgentsBedrockAgentMCPElicitationEvent object`

    An MCP server needs a person to act before it can finish a tool call, for example to sign in or give consent at a link. MCP calls this an elicitation. The person is the one who signed in through an identity provider and created the session: the `person_actor` in the session's `created_by`. The service sends this event only on a session that a person created and whose agent names a gateway that takes the person's token. On any other session, for example one whose `created_by` is a `role_actor`, a tool call whose MCP server asks ends with an error result.

    Show the request to the person, then send a `user.mcp_elicitation_response` event. Until then, or until a `user.interrupt` reaches the thread, the call waits. Such an interrupt ends the tool call with an error result, and the service applies no answer after it. The wait has no default answer and no time limit, but you can answer only while the session accepts events: a terminated or archived session accepts none. If the person needs a new link, send `accept`. A new link comes only if the MCP server asks again.

    Act on this event when it arrives. Do not wait for `session.status_idle`, which comes only when every thread is idle. The `session.thread_status_idle` event of the waiting thread has `stop_reason.type` `requires_action`, and its `stop_reason.event_ids` holds this event's id.

    - `type: "agent.mcp_elicitation"`

    - `id: string`

      Identifier for this event. A child thread's event has two copies, one in each stream, with the same id. A `user.mcp_elicitation_response` names it in `mcp_elicitation_id`.

      pattern: ^sevt_(local_)?01[1-9A-HJ-NP-Za-km-z]{22}$

    - `mcp_server_name: string`

      Name of the MCP server that asks. It is the same name as on the `agent.mcp_tool_use` event of the waiting call, and it names an entry of `mcp_servers` on the agent whose thread made the call.

    - `mcp_tool_use_id: string`

      The id of the `agent.mcp_tool_use` event of the waiting call. That event has the tool's name. If a child thread made the call, that event may be in the child thread's stream and not in the primary thread's stream. On the primary thread's copy of this event, `session_thread_id` names that thread.

      pattern: ^sevt_(local_)?01[1-9A-HJ-NP-Za-km-z]{22}$

    - `processed_at: string`

      Timestamp when this event was processed.

      format: date-time

    - `request: BetaManagedAgentsBedrockMCPElicitationRequest`

      What the MCP server asks the person to do.

      - `BetaManagedAgentsBedrockMCPElicitationURLRequest object`

        A link that the MCP server asks the person to open. The MCP server writes both the link and the message, and the service checks the form of the link and its host, not the page that it leads to. Every AWS account shares that host, so the host does not show who made the link or where it leads. Treat the link and the message as untrusted content from the MCP server. Show the person the whole link and which MCP server asks (`mcp_server_name` on the `agent.mcp_elicitation` event). Do not fetch or open the link until the person chooses to. Open it in a browser view that neither your application nor a model can read.

        - `type: "url"`

        - `message: string`

          Plain text from the MCP server, at most 10,000 characters. Empty when the MCP server gave none. The service takes the link out of this text: a word that holds the link's host reads `[link removed]`, and the whole text reads `[link removed]` when another word holds a part of the link that can be secret. Show it as plain text. Do not turn any address in it into a clickable link.

        - `url: string or null`

          The link, an `https` address of at most 8,192 bytes on the host `bedrock-agentcore.{region}.amazonaws.com`, where `{region}` is the AWS Region in the gateway's `gateway_arn`, with no port, user name or password. Only the person who created the session can read it. Every other caller gets null: to get the link, your application must read this event while signed in as that person.

    - `session_thread_id: string or null`

      The id of the child thread that made the call. It has a value only on the copy of this event in the primary thread's stream. Null on the child thread's own stream, and when the primary thread made the call. Both copies have the same `id`, so answer once.

      pattern: ^sthr_(local_)?01[1-9A-HJ-NP-Za-km-z]{22}$

  - `BetaManagedAgentsBedrockUserMCPElicitationResponseEvent object`

    An answer to an `agent.mcp_elicitation`, as the service returns it. The event list holds only the answer that the service applied. The response to your send-events request holds this event for every answer, even for an answer that the service did not apply.

    - `type: "user.mcp_elicitation_response"`

    - `id: string`

      Unique identifier for this event.

      pattern: ^sevt_(local_)?01[1-9A-HJ-NP-Za-km-z]{22}$

    - `mcp_elicitation_id: string`

      The id of the `agent.mcp_elicitation` event that this answers.

      pattern: ^sevt_(local_)?01[1-9A-HJ-NP-Za-km-z]{22}$

    - `processed_at: string or null`

      Timestamp when the service applied the answer. Null until then, so it is always null in the response to your send-events request.

      format: date-time

    - `response: BetaManagedAgentsBedrockMCPElicitationResponse`

      The answer. More types can be added: if you read a type that you do not recognize, treat the elicitation as answered.

      - `BetaManagedAgentsBedrockMCPElicitationAccept object`

        Send this in any of three cases: your application has completed the consent (see the parameters of `user.mcp_elicitation_response`), the person has already given the same consent at a different link, or the person needs a new link. The service then makes the tool call again with the same input, and writes no second `agent.mcp_tool_use` event. If the tool is by then removed or disabled, or the `mcp_servers` entry of that name has changed, the service does not make the call, and the tool call ends with an error result. If the first call already changed something, that change can happen twice. `accept` does not show that the consent succeeded: only the MCP server knows that, and it can ask again with a new `agent.mcp_elicitation`.

        - `type: "accept"`

      - `BetaManagedAgentsBedrockMCPElicitationDecline object`

        The person said no. The tool call ends with an error result.

        - `type: "decline"`

      - `BetaManagedAgentsBedrockMCPElicitationCancel object`

        The person left without choosing. The tool call ends with an error result.

        - `type: "cancel"`

    - `sent_by: BetaManagedAgentsCallerIdentity or null`

      The caller that sent this event. Null when no sender was recorded.

    - `session_thread_id: string or null`

      The id of the child thread that waited. Null if the primary thread made the call. It can also be null in the response to your send-events request, for an answer that the service did not apply. This event is in the primary thread's stream.

      pattern: ^sthr_(local_)?01[1-9A-HJ-NP-Za-km-z]{22}$

  - `BetaManagedAgentsSpanModelRequestStartEvent object`

    Emitted when a model request is initiated by the agent.

    - `type: "span.model_request_start"`

    - `id: string`

      Unique identifier for this event.

    - `processed_at: string`

      Timestamp when the model request started.

      format: date-time

  - `BetaManagedAgentsSpanModelRequestEndEvent object`

    Emitted when a model request completes.

    - `type: "span.model_request_end"`

    - `id: string`

      Unique identifier for this event.

    - `is_error: boolean or null`

      Whether the model request resulted in an error.

    - `model_request_start_id: string`

      The id of the corresponding `span.model_request_start` event.

    - `model_usage: BetaManagedAgentsSpanModelUsage`

      Token usage for this model request.

      - `cache_creation_input_tokens: number`

        Tokens used to create prompt cache in this request.

        format: int32

      - `cache_read_input_tokens: number`

        Tokens read from prompt cache in this request.

        format: int32

      - `input_tokens: number`

        Input tokens consumed by this request.

        format: int32

      - `output_tokens: number`

        Output tokens generated by this request.

        format: int32

      - `speed: optional "standard" or "fast" or null`

        Inference speed tier this request actually ran at. Mirrors `usage.speed` on /v1/messages. Only present when the fast-mode beta is active.

        - `"standard"`

        - `"fast"`

    - `processed_at: string`

      Timestamp when the model request completed.

      format: date-time

  - `BetaManagedAgentsSpanOutcomeEvaluationStartEvent object`

    Emitted when an outcome evaluation cycle begins.

    - `type: "span.outcome_evaluation_start"`

    - `id: string`

      Unique identifier for this event.

    - `iteration: number`

      0-indexed revision cycle. 0 is the first evaluation; 1 is the re-evaluation after the first revision; etc.

      format: int32

    - `outcome_id: string`

      The `outc_` ID of the outcome being evaluated.

    - `processed_at: string`

      Timestamp when outcome evaluation started.

      format: date-time

  - `BetaManagedAgentsSpanOutcomeEvaluationOngoingEvent object`

    Periodic heartbeat emitted while an outcome evaluation cycle is in progress. Distinguishes 'evaluation is actively running' from 'evaluation is stuck' between the corresponding `span.outcome_evaluation_start` and `span.outcome_evaluation_end` events.

    - `type: "span.outcome_evaluation_ongoing"`

    - `id: string`

      Unique identifier for this event.

    - `iteration: number`

      0-indexed revision cycle, matching the corresponding `span.outcome_evaluation_start`.

      format: int32

    - `outcome_id: string`

      The `outc_` ID of the outcome being evaluated.

    - `processed_at: string`

      Timestamp when this heartbeat was emitted.

      format: date-time

  - `BetaManagedAgentsSpanOutcomeEvaluationEndEvent object`

    Emitted when an outcome evaluation cycle completes. Carries the verdict and aggregate token usage. A verdict of `needs_revision` means another evaluation cycle follows; `satisfied`, `max_iterations_reached`, `failed`, or `interrupted` are terminal — no further evaluation cycles follow.

    - `type: "span.outcome_evaluation_end"`

    - `id: string`

      Unique identifier for this event.

    - `explanation: string`

      Human-readable explanation of the verdict. For `needs_revision`, describes which criteria failed and why.

    - `iteration: number`

      0-indexed revision cycle, matching the corresponding `span.outcome_evaluation_start`.

      format: int32

    - `outcome_evaluation_start_id: string`

      The id of the corresponding `span.outcome_evaluation_start` event.

    - `outcome_id: string`

      The `outc_` ID of the outcome being evaluated.

    - `processed_at: string`

      Timestamp when outcome evaluation ended.

      format: date-time

    - `result: string`

      Evaluation verdict. 'satisfied': criteria met, session goes idle. 'needs_revision': criteria not met, another revision cycle follows. 'max_iterations_reached': evaluation budget exhausted with criteria still unmet — one final acknowledgment turn follows before the session goes idle, but no further evaluation runs. 'failed': grader determined the rubric does not apply to the deliverables. 'interrupted': user sent an interrupt while evaluation was in progress.

    - `usage: BetaManagedAgentsSpanModelUsage`

      Aggregate token usage for this evaluation cycle. Sums across all grader model requests within the cycle.

- `next_page: optional string`

  Opaque cursor for the next page. Omitted when there are no more results.

  pattern: ^page_[A-Za-z0-9_-]+$

#### Example

```bash
curl https://bedrock.$AWS_REGION.amazonaws.com/anthropic/v1/sessions/$SESSION_ID/events \
    -H 'anthropic-version: 2026-10-21' \
    -H 'anthropic-beta: managed-agents-2026-04-01' \
    --aws-sigv4 "aws:amz:$AWS_REGION:bedrock" \
    --user "$AWS_ACCESS_KEY_ID:$AWS_SECRET_ACCESS_KEY" \
    -H "x-amz-security-token: $AWS_SESSION_TOKEN"
```

##### Response (200)

```json
{
  "data": [
    {
      "id": "sevt_011CZkZGPp1iBcp4kaQSihUm",
      "content": [
        {
          "text": "Summarize claim 2291.",
          "type": "text"
        }
      ],
      "sent_by": {
        "arn": "arn:aws:iam::111122223333:role/ExampleRole",
        "role_id": "AROAEXAMPLEID",
        "type": "role_actor"
      },
      "type": "user.message",
      "processed_at": "2026-03-15T10:00:00Z"
    }
  ],
  "next_page": "page_N"
}
```

### Send Events

**POST** `/anthropic/v1/sessions/{session_id}/events`

Sends events to the session. Unless it holds only `user.interrupt` events, the request tries to start the session's sandbox if none is running. In a session that has an `s3_mount` or `s3_object` resource, the request does not wait for the sandbox: if the sandbox does not start, the request still succeeds. In such a session, `session.error` events report a failed mount or copy, or a `working_directory` that cannot be created, and can report other causes. Messages the session accepted are kept if the sandbox does not start, so do not send them again. In a session with no S3 resource and no S3 skills folder, the request can wait for the sandbox and fail if it does not start.

#### Path parameters

- `session_id: string`

  Session ID to send events to.

#### Headers

- `"anthropic-version": optional string`

  The version of the Claude API you want to use.

  Read more about versioning and our version history [here](https://platform.claude.com/docs/en/api/versioning?sdk=http).

- `"anthropic-beta": optional array of AnthropicBeta`

  This endpoint is in beta: requests must send `managed-agents-2026-04-01` in this header.

  - `string`

  - `"computer-use-2024-10-22"`

  - `"computer-use-2025-01-24"`

  - `"output-128k-2025-02-19"`

  - `"mcp-client-2025-04-04"`

  - `"mcp-client-2025-11-20"`

  - `"dev-full-thinking-2025-05-14"`

  - `"interleaved-thinking-2025-05-14"`

  - `"code-execution-2025-05-22"`

  - `"context-1m-2025-08-07"`

  - `"context-management-2025-06-27"`

  - `"model-context-window-exceeded-2025-08-26"`

  - `"fast-mode-2026-02-01"`

  - `"output-300k-2026-03-24"`

  - `"user-profiles-2026-03-24"`

  - `"user-profiles-2026-08-18"`

  - `"user-profiles-2026-09-04"`

  - `"advisor-tool-2026-03-01"`

  - `"managed-agents-2026-04-01"`

  - `"dreaming-2026-04-21"`

  - `"thinking-token-count-2026-05-13"`

  - `"server-side-fallback-2026-06-01"`

  - `"server-side-fallback-2026-07-01"`

  - `"fallback-credit-2026-06-01"`

  - `"fallback-credit-2026-07-01"`

  - `"agent-memory-2026-07-22"`

  - `"mid-conversation-tool-changes-2026-07-01"`

  - `"compact-2026-01-12"`

  - `"computer-use-2025-11-24"`

  - `"mcp-tunnels-2026-06-22"`

  - `"structured-outputs-2025-11-13"`

  - `"task-budgets-2026-03-13"`

  - `"thinking-display-updates-2026-08-18"`

  - `"mid-conversation-output-config-2026-07-01"`

  - `"thinking-binding-controls-2026-08-01"`

  - `"mid-conversation-system-clear-at-2026-08-21"`

  - `"compact-2026-09-04"`

  - `"inline-tools-2026-09-15"`

  - `"mcp-client-2026-09-15"`

  - `"ce-plugins-2026-09-01"`

  - `"spend-limit-reads-2026-09-26"`

  - `"telemetry-destinations-2026-08-11"`

  - `"webhooks-2026-10-07"`

  - `"admin-user-sign-out-2026-10-08"`

  - `"message-threads-2026-08-12"`

  - `"analytics-usage-cost-2026-08-24"`

  - `"experimental-claude-tag-2026-10-21"`

  - `"admin-ip-allowlist-2026-10-22"`

  - `"ce-claude-code-managed-settings-2026-10-06"`

  - `"ce-connectors-2026-09-16"`

  - `"ce-project-tags-2026-10-09"`

  - `"efs-2026-10-01"`

  - `"google-managed-data-controls-2026-09-01"`

  - `"mcp-client-2026-11-21"`

  - `"platform-efs-attestation-2026-11-05"`

  - `"resumption-2026-10-08"`

  - `"thinking-display-titles-2026-12-01"`

  - `"user-profiles-billing-2026-10-01"`

#### Body parameters

- `events: array of BetaManagedAgentsBedrockEventParams`

  Events to send to the `session`, applied in order. Maximum 1000 events.

  - `BetaManagedAgentsBedrockUserMessageEventParams object`

    Parameters for sending a user message to the session.

    - `type: "user.message"`

    - `content: array of BetaManagedAgentsBedrockUserContentBlock`

      Array of content blocks for the user message.

      - `BetaManagedAgentsTextBlock object`

        Regular text content.

        - `type: "text"`

        - `text: string`

          The text content.

          minLength: 1

      - `BetaManagedAgentsBedrockImageBlock object`

        Image content, specified directly as base64 data. Amazon Bedrock does not take an image by URL or by file ID.

        - `type: "image"`

        - `source: BetaManagedAgentsBedrockImageSource`

          The source of the image data.

          - `BetaManagedAgentsBase64ImageSource object`

            Base64-encoded image data.

            - `type: "base64"`

            - `data: string`

              Base64-encoded image data.

              minLength: 1

            - `media_type: string`

              MIME type of the image (e.g., "image/png", "image/jpeg", "image/gif", "image/webp").

              minLength: 1

      - `BetaManagedAgentsBedrockDocumentBlock object`

        Document content, specified directly as base64 data or as text. Amazon Bedrock does not take a document by URL or by file ID. A base64 document must be a PDF, with `media_type` set to `application/pdf`.

        - `type: "document"`

        - `source: BetaManagedAgentsBedrockDocumentSource`

          The source of the document data.

          - `BetaManagedAgentsBase64DocumentSource object`

            Base64-encoded document data.

            - `type: "base64"`

            - `data: string`

              Base64-encoded document data.

              minLength: 1

            - `media_type: string`

              MIME type of the document (e.g., "application/pdf").

              minLength: 1

          - `BetaManagedAgentsPlainTextDocumentSource object`

            Plain text document content.

            - `type: "text"`

            - `data: string`

              The plain text content.

              minLength: 1

            - `media_type: "text/plain"`

              MIME type of the text content. Must be "text/plain".

        - `context: optional string or null`

          Additional context about the document for the model.

        - `title: optional string or null`

          The title of the document.

  - `BetaManagedAgentsUserInterruptEventParams object`

    Parameters for sending an interrupt to pause the agent.

    - `type: "user.interrupt"`

    - `session_thread_id: optional string or null`

      If absent, interrupts every non-archived thread in a multiagent session (or the primary alone in a single-agent session). If present, interrupts only the named thread.

  - `BetaManagedAgentsUserToolConfirmationEventParams object`

    Parameters for confirming or denying a tool execution request.

    - `type: "user.tool_confirmation"`

    - `result: "allow" or "deny"`

      The confirmation result: 'allow' or 'deny'.

      - `"allow"`

      - `"deny"`

    - `tool_use_id: string`

      The id of the `agent.tool_use`, `agent.mcp_tool_use` or `agent.custom_tool_use` event this confirmation answers. That event has `evaluated_permission` `ask`. Answer as soon as it arrives. A `session.status_idle` [event's](https://platform.claude.com/docs/en/api/beta/sessions/events/list?sdk=http#beta_managed_agents_session_requires_action.event_ids) `stop_reason.event_ids` field can also list the id, but that event can come much later, or never.

      minLength: 1, maxLength: 128

    - `deny_message: optional string or null`

      Optional message providing context for a 'deny' decision. Only allowed when result is 'deny'.

      maxLength: 10000

  - `BetaManagedAgentsUserCustomToolResultEventParams object`

    Parameters for providing the result of a custom tool execution.

    - `type: "user.custom_tool_result"`

    - `custom_tool_use_id: string`

      The id of the `agent.custom_tool_use` event this result corresponds to. A `session.status_idle` [event's](https://platform.claude.com/docs/en/api/beta/sessions/events/list?sdk=http#beta_managed_agents_session_requires_action.event_ids) `stop_reason.event_ids` field can also list the id, but that event can come much later, or never.

      minLength: 1, maxLength: 128

    - `content: optional array of BetaManagedAgentsTextBlock or BetaManagedAgentsImageBlock or BetaManagedAgentsDocumentBlock or BetaManagedAgentsSearchResultBlock`

      The result content returned by the tool.

      - `BetaManagedAgentsTextBlock object`

        Regular text content.

      - `BetaManagedAgentsImageBlock object`

        Image content specified directly as base64 data or as a reference via a URL.

        - `type: "image"`

        - `source: BetaManagedAgentsBase64ImageSource or BetaManagedAgentsURLImageSource or BetaManagedAgentsFileImageSource`

          The source of the image data.

          - `BetaManagedAgentsBase64ImageSource object`

            Base64-encoded image data.

          - `BetaManagedAgentsURLImageSource object`

            Image referenced by URL.

            - `type: "url"`

            - `url: string`

              URL of the image to fetch.

              minLength: 1

          - `BetaManagedAgentsFileImageSource object`

            Image referenced by file ID.

            - `type: "file"`

            - `file_id: string`

              ID of a previously uploaded file.

              minLength: 1

      - `BetaManagedAgentsDocumentBlock object`

        Document content, either specified directly as base64 data, as text, or as a reference via a URL.

        - `type: "document"`

        - `source: BetaManagedAgentsBase64DocumentSource or BetaManagedAgentsPlainTextDocumentSource or BetaManagedAgentsURLDocumentSource or BetaManagedAgentsFileDocumentSource`

          The source of the document data.

          - `BetaManagedAgentsBase64DocumentSource object`

            Base64-encoded document data.

          - `BetaManagedAgentsPlainTextDocumentSource object`

            Plain text document content.

          - `BetaManagedAgentsURLDocumentSource object`

            Document referenced by URL.

            - `type: "url"`

            - `url: string`

              URL of the document to fetch.

              minLength: 1

          - `BetaManagedAgentsFileDocumentSource object`

            Document referenced by file ID.

            - `type: "file"`

            - `file_id: string`

              ID of a previously uploaded file.

              minLength: 1

        - `context: optional string or null`

          Additional context about the document for the model.

        - `title: optional string or null`

          The title of the document.

      - `BetaManagedAgentsSearchResultBlock object`

        A block containing a web search result.

        - `type: "search_result"`

        - `citations: BetaManagedAgentsSearchResultCitations`

          Citation settings for this search result.

          - `enabled: boolean`

            Whether citations are enabled for this search result.

        - `content: array of BetaManagedAgentsSearchResultContent`

          Array of text content blocks from the search result.

          - `type: "text"`

          - `text: string`

            The text content.

            minLength: 1

        - `source: string`

          The URL source of the search result.

          minLength: 1

        - `title: string`

          The title of the search result.

          minLength: 1

    - `is_error: optional boolean or null`

      Whether the tool execution resulted in an error.

  - `BetaManagedAgentsSystemMessageEventParams object`

    Privileged context for the accompanying turn and all subsequent turns, appended to the session's system context as a `role: "system"` turn rather than replacing the top-level system prompt. At most one per request: it must be the final event and immediately follow the `user.message`, `user.tool_result`, or `user.custom_tool_result` it accompanies. Only supported on models that accept mid-conversation system messages.

    - `type: "system.message"`

    - `content: array of BetaManagedAgentsSystemContentBlock`

      System content blocks to append. Text-only.

      - `type: "text"`

      - `text: string`

        The text content.

        minLength: 1

  - `BetaManagedAgentsBedrockUserMCPElicitationResponseEventParams object`

    Parameters for answering an `agent.mcp_elicitation` event. Your application must send it while signed in as the person who created the session. Signing in at the link does not complete a consent: after it, the browser returns to your application, and your application reports that return on a route that AWS defines, with the credentials of whoever is signed in to your application in that browser.

    Send `accept` after that step, or in the other cases that `accept` lists. Amazon Bedrock can also send `accept` after that step, as the person. A second answer has no effect, so your application can always send its own. Send `decline` if the person says no, and `cancel` if the person leaves without choosing. An answer, an interrupt, an archive or a delete does not disable the link or take back a consent.

    The service applies only the first answer. A 200 response does not show that the service applied your answer. On a session that accepts events, a repeated answer gets a 200 response, and so does an answer after the call has ended. To find the applied answer, look in the session's event list, not a child thread's, for an event with this `mcp_elicitation_id`. If there is none, the elicitation still waits only if its id is in `stop_reason.event_ids` of the latest status event of a thread that is not `terminated`.

    A send-events request that holds this event can also hold other `user.mcp_elicitation_response` events and `user.interrupt` events, and fails with a 400 error if it holds any other type. Events apply in the order sent, so an `accept` followed by a `user.interrupt` that reaches the thread makes no tool call. If the service does not support MCP elicitation, a request that holds this event fails with a 400 error.

    - `type: "user.mcp_elicitation_response"`

    - `mcp_elicitation_id: string`

      The id of the `agent.mcp_elicitation` event to answer. 1-128 characters, starting with `sevt_`. An id that matches no such event in the session fails with a 400 error. When the error has details, `error.details.error_code` is `mcp_elicitation_not_found`.

      minLength: 1, maxLength: 128, pattern: ^sevt_

    - `response: BetaManagedAgentsBedrockMCPElicitationResponse`

      The answer, as an object with `type` set to `accept`, `decline` or `cancel`, for example `{"type": "accept"}`.

      - `BetaManagedAgentsBedrockMCPElicitationAccept object`

        Send this in any of three cases: your application has completed the consent (see the parameters of `user.mcp_elicitation_response`), the person has already given the same consent at a different link, or the person needs a new link. The service then makes the tool call again with the same input, and writes no second `agent.mcp_tool_use` event. If the tool is by then removed or disabled, or the `mcp_servers` entry of that name has changed, the service does not make the call, and the tool call ends with an error result. If the first call already changed something, that change can happen twice. `accept` does not show that the consent succeeded: only the MCP server knows that, and it can ask again with a new `agent.mcp_elicitation`.

        - `type: "accept"`

      - `BetaManagedAgentsBedrockMCPElicitationDecline object`

        The person said no. The tool call ends with an error result.

        - `type: "decline"`

      - `BetaManagedAgentsBedrockMCPElicitationCancel object`

        The person left without choosing. The tool call ends with an error result.

        - `type: "cancel"`

#### Returns

- `BetaManagedAgentsSendBedrockSessionEvents object`

  Events that were successfully sent to the session.

  - `data: array of BetaManagedAgentsBedrockInputEvent`

    Sent events

    - `BetaManagedAgentsBedrockUserMessageEvent object`

      A user message event in the session conversation.

      - `type: "user.message"`

      - `id: string`

        Unique identifier for this event.

        pattern: ^sevt_(local_)?01[1-9A-HJ-NP-Za-km-z]{22}$

      - `content: array of BetaManagedAgentsTextBlock or BetaManagedAgentsImageBlock or BetaManagedAgentsDocumentBlock or BetaManagedAgentsRedactedBlock`

        Array of content blocks comprising the user message.

        - `BetaManagedAgentsTextBlock object`

          Regular text content.

          - `type: "text"`

          - `text: string`

            The text content.

            minLength: 1

        - `BetaManagedAgentsImageBlock object`

          Image content specified directly as base64 data or as a reference via a URL.

          - `type: "image"`

          - `source: BetaManagedAgentsBase64ImageSource or BetaManagedAgentsURLImageSource or BetaManagedAgentsFileImageSource`

            The source of the image data.

            - `BetaManagedAgentsBase64ImageSource object`

              Base64-encoded image data.

              - `type: "base64"`

              - `data: string`

                Base64-encoded image data.

                minLength: 1

              - `media_type: string`

                MIME type of the image (e.g., "image/png", "image/jpeg", "image/gif", "image/webp").

                minLength: 1

            - `BetaManagedAgentsURLImageSource object`

              Image referenced by URL.

              - `type: "url"`

              - `url: string`

                URL of the image to fetch.

                minLength: 1

            - `BetaManagedAgentsFileImageSource object`

              Image referenced by file ID.

              - `type: "file"`

              - `file_id: string`

                ID of a previously uploaded file.

                minLength: 1

        - `BetaManagedAgentsDocumentBlock object`

          Document content, either specified directly as base64 data, as text, or as a reference via a URL.

          - `type: "document"`

          - `source: BetaManagedAgentsBase64DocumentSource or BetaManagedAgentsPlainTextDocumentSource or BetaManagedAgentsURLDocumentSource or BetaManagedAgentsFileDocumentSource`

            The source of the document data.

            - `BetaManagedAgentsBase64DocumentSource object`

              Base64-encoded document data.

              - `type: "base64"`

              - `data: string`

                Base64-encoded document data.

                minLength: 1

              - `media_type: string`

                MIME type of the document (e.g., "application/pdf").

                minLength: 1

            - `BetaManagedAgentsPlainTextDocumentSource object`

              Plain text document content.

              - `type: "text"`

              - `data: string`

                The plain text content.

                minLength: 1

              - `media_type: "text/plain"`

                MIME type of the text content. Must be "text/plain".

            - `BetaManagedAgentsURLDocumentSource object`

              Document referenced by URL.

              - `type: "url"`

              - `url: string`

                URL of the document to fetch.

                minLength: 1

            - `BetaManagedAgentsFileDocumentSource object`

              Document referenced by file ID.

              - `type: "file"`

              - `file_id: string`

                ID of a previously uploaded file.

                minLength: 1

          - `context: optional string or null`

            Additional context about the document for the model.

          - `title: optional string or null`

            The title of the document.

        - `BetaManagedAgentsRedactedBlock object`

          Placeholder for content withheld by Anthropic model policy.

          - `type: "redacted"`

      - `sent_by: BetaManagedAgentsCallerIdentity or null`

        The caller that sent this event. Null when no sender was recorded.

        - `BetaManagedAgentsPersonActor object`

          A person who signed in through an identity provider.

          - `type: "person_actor"`

          - `issuer: string`

            The person's identity provider.

            maxLength: 512

          - `subject: string`

            The person's subject at that identity provider.

            maxLength: 1024

        - `BetaManagedAgentsRoleActor object`

          An IAM role.

          - `type: "role_actor"`

          - `arn: string`

            The IAM role's ARN.

            maxLength: 768

          - `role_id: string`

            The IAM role's unique ID.

            maxLength: 128

        - `BetaManagedAgentsIAMUserActor object`

          An IAM user.

          - `type: "iam_user_actor"`

          - `arn: string`

            The IAM user's ARN at the time of the request. Renaming the user changes its ARN and not its ID.

            maxLength: 768

          - `iam_user_id: string`

            The IAM user's unique ID.

            maxLength: 128

        - `BetaManagedAgentsRootUserActor object`

          The root user of an AWS account.

          - `type: "root_user_actor"`

          - `arn: string`

            The root user's ARN.

            maxLength: 768

      - `processed_at: optional string`

        Timestamp when the agent finished processing this message. Omitted while the event is queued.

        format: date-time

    - `BetaManagedAgentsBedrockUserInterruptEvent object`

      An interrupt event that pauses agent execution and returns control to the user.

      - `type: "user.interrupt"`

      - `id: string`

        Unique identifier for this event.

        pattern: ^sevt_(local_)?01[1-9A-HJ-NP-Za-km-z]{22}$

      - `sent_by: BetaManagedAgentsCallerIdentity or null`

        The caller that sent this event. Null when no sender was recorded.

      - `processed_at: optional string`

        Timestamp when the interrupt was processed. Omitted while the event is queued.

        format: date-time

      - `session_thread_id: optional string`

        If absent, interrupts every non-archived thread in a multiagent session (or the primary alone in a single-agent session). If present, interrupts only the named thread.

        pattern: ^sthr_(local_)?01[1-9A-HJ-NP-Za-km-z]{22}$

    - `BetaManagedAgentsBedrockUserToolConfirmationEvent object`

      A tool confirmation event that approves or denies a pending tool execution.

      - `type: "user.tool_confirmation"`

      - `id: string`

        Unique identifier for this event.

        pattern: ^sevt_(local_)?01[1-9A-HJ-NP-Za-km-z]{22}$

      - `result: "allow" or "deny"`

        The confirmation result: 'allow' or 'deny'.

        - `"allow"`

        - `"deny"`

      - `sent_by: BetaManagedAgentsCallerIdentity or null`

        The caller that sent this event. Null when no sender was recorded.

      - `tool_use_id: string`

        The id of the `agent.tool_use`, `agent.mcp_tool_use` or `agent.custom_tool_use` event this confirmation answers. That event has `evaluated_permission` `ask`. A `session.status_idle` event's `stop_reason.event_ids` field can also list the id, but that event can come much later, or never.

        pattern: ^(sevt_|toolu_)[A-Za-z0-9_-]+$

      - `deny_message: optional string`

        Message providing context for a 'deny' decision.

      - `processed_at: optional string`

        Timestamp when the confirmation was processed. Omitted while the event is queued.

        format: date-time

      - `session_thread_id: optional string`

        Set by the server to the subagent thread this confirmation was routed to. Omitted when it was routed to the primary thread.

        pattern: ^sthr_(local_)?01[1-9A-HJ-NP-Za-km-z]{22}$

    - `BetaManagedAgentsBedrockUserCustomToolResultEvent object`

      Event sent by the client providing the result of a custom tool execution.

      - `type: "user.custom_tool_result"`

      - `id: string`

        Unique identifier for this event.

        pattern: ^sevt_(local_)?01[1-9A-HJ-NP-Za-km-z]{22}$

      - `custom_tool_use_id: string`

        The id of the `agent.custom_tool_use` event this result corresponds to. A `session.status_idle` event's `stop_reason.event_ids` field can also list the id, but that event can come much later, or never.

      - `sent_by: BetaManagedAgentsCallerIdentity or null`

        The caller that sent this event. Null when no sender was recorded.

      - `content: optional array of BetaManagedAgentsTextBlock or BetaManagedAgentsImageBlock or BetaManagedAgentsDocumentBlock or BetaManagedAgentsSearchResultBlock`

        The result content returned by the tool.

        - `BetaManagedAgentsTextBlock object`

          Regular text content.

        - `BetaManagedAgentsImageBlock object`

          Image content specified directly as base64 data or as a reference via a URL.

        - `BetaManagedAgentsDocumentBlock object`

          Document content, either specified directly as base64 data, as text, or as a reference via a URL.

        - `BetaManagedAgentsSearchResultBlock object`

          A block containing a web search result.

          - `type: "search_result"`

          - `citations: BetaManagedAgentsSearchResultCitations`

            Citation settings for this search result.

            - `enabled: boolean`

              Whether citations are enabled for this search result.

          - `content: array of BetaManagedAgentsSearchResultContent`

            Array of text content blocks from the search result.

            - `type: "text"`

            - `text: string`

              The text content.

              minLength: 1

          - `source: string`

            The URL source of the search result.

            minLength: 1

          - `title: string`

            The title of the search result.

            minLength: 1

      - `is_error: optional boolean`

        Whether the tool execution resulted in an error.

      - `processed_at: optional string`

        Timestamp when this result was processed. Omitted while the event is queued.

        format: date-time

      - `session_thread_id: optional string`

        Set by the server to the subagent thread this result was routed to. Omitted when it was routed to the primary thread.

        pattern: ^sthr_(local_)?01[1-9A-HJ-NP-Za-km-z]{22}$

    - `BetaManagedAgentsBedrockSystemMessageEvent object`

      A mid-conversation system message event. Carries system-role content that is appended to the session as a `role: "system"` turn.

      - `type: "system.message"`

      - `id: string`

        Unique identifier for this event.

        pattern: ^sevt_(local_)?01[1-9A-HJ-NP-Za-km-z]{22}$

      - `content: array of BetaManagedAgentsSystemContentBlock`

        System content blocks. Text-only.

        - `type: "text"`

        - `text: string`

          The text content.

          minLength: 1

      - `sent_by: BetaManagedAgentsCallerIdentity or null`

        The caller that sent this event. Null when no sender was recorded.

      - `processed_at: optional string`

        Timestamp when this system message was processed. Omitted while the event is queued.

        format: date-time

    - `BetaManagedAgentsBedrockUserMCPElicitationResponseEvent object`

      An answer to an `agent.mcp_elicitation`, as the service returns it. The event list holds only the answer that the service applied. The response to your send-events request holds this event for every answer, even for an answer that the service did not apply.

      - `type: "user.mcp_elicitation_response"`

      - `id: string`

        Unique identifier for this event.

        pattern: ^sevt_(local_)?01[1-9A-HJ-NP-Za-km-z]{22}$

      - `mcp_elicitation_id: string`

        The id of the `agent.mcp_elicitation` event that this answers.

        pattern: ^sevt_(local_)?01[1-9A-HJ-NP-Za-km-z]{22}$

      - `processed_at: string or null`

        Timestamp when the service applied the answer. Null until then, so it is always null in the response to your send-events request.

        format: date-time

      - `response: BetaManagedAgentsBedrockMCPElicitationResponse`

        The answer. More types can be added: if you read a type that you do not recognize, treat the elicitation as answered.

        - `BetaManagedAgentsBedrockMCPElicitationAccept object`

          Send this in any of three cases: your application has completed the consent (see the parameters of `user.mcp_elicitation_response`), the person has already given the same consent at a different link, or the person needs a new link. The service then makes the tool call again with the same input, and writes no second `agent.mcp_tool_use` event. If the tool is by then removed or disabled, or the `mcp_servers` entry of that name has changed, the service does not make the call, and the tool call ends with an error result. If the first call already changed something, that change can happen twice. `accept` does not show that the consent succeeded: only the MCP server knows that, and it can ask again with a new `agent.mcp_elicitation`.

          - `type: "accept"`

        - `BetaManagedAgentsBedrockMCPElicitationDecline object`

          The person said no. The tool call ends with an error result.

          - `type: "decline"`

        - `BetaManagedAgentsBedrockMCPElicitationCancel object`

          The person left without choosing. The tool call ends with an error result.

          - `type: "cancel"`

      - `sent_by: BetaManagedAgentsCallerIdentity or null`

        The caller that sent this event. Null when no sender was recorded.

      - `session_thread_id: string or null`

        The id of the child thread that waited. Null if the primary thread made the call. It can also be null in the response to your send-events request, for an answer that the service did not apply. This event is in the primary thread's stream.

        pattern: ^sthr_(local_)?01[1-9A-HJ-NP-Za-km-z]{22}$

#### Example

```bash
curl https://bedrock.$AWS_REGION.amazonaws.com/anthropic/v1/sessions/$SESSION_ID/events \
    -H 'Content-Type: application/json' \
    -H 'anthropic-version: 2026-10-21' \
    -H 'anthropic-beta: managed-agents-2026-04-01' \
    --aws-sigv4 "aws:amz:$AWS_REGION:bedrock" \
    --user "$AWS_ACCESS_KEY_ID:$AWS_SECRET_ACCESS_KEY" \
    -H "x-amz-security-token: $AWS_SESSION_TOKEN" \
    -d '{
          "events": [
            {
              "content": [
                {
                  "text": "Summarize claim 2291.",
                  "type": "text"
                }
              ],
              "type": "user.message"
            }
          ]
        }'
```

##### Response (200)

```json
{
  "data": [
    {
      "id": "sevt_011CZkZGPp1iBcp4kaQSihUm",
      "content": [
        {
          "text": "Summarize claim 2291.",
          "type": "text"
        }
      ],
      "sent_by": {
        "arn": "arn:aws:iam::111122223333:role/ExampleRole",
        "role_id": "AROAEXAMPLEID",
        "type": "role_actor"
      },
      "type": "user.message",
      "processed_at": "2026-03-15T10:00:00Z"
    }
  ]
}
```

### Stream Events

**GET** `/anthropic/v1/sessions/{session_id}/events/stream`

Streams the session's events. The result of a built-in tool call can be a `user.tool_result` event or an `agent.tool_result` event, so handle both.

#### Path parameters

- `session_id: string`

  Session ID to stream events from.

#### Query parameters

- `"event_deltas[]": optional array of BetaManagedAgentsBedrockDeltaType`

  When set, this connection also receives streaming deltas (`event_start`, `event_delta`) while an event is being produced, before the event itself arrives. Deltas are best-effort; when the final event is produced it carries the complete content. A model request that ends early (an error or interrupt) produces no final event — its terminal `span.model_request_end` closes the preview. Accepts one or more event types to preview and may be repeated: `agent.message` streams `content_delta` fragments; `agent.thinking` is start-only — a signal that the agent has begun extended thinking, concluded by the `agent.thinking` event itself. Only previews of the requested event types are sent.

  - `"agent.message"`

  - `"agent.thinking"`

#### Headers

- `"anthropic-version": optional string`

  The version of the Claude API you want to use.

  Read more about versioning and our version history [here](https://platform.claude.com/docs/en/api/versioning?sdk=http).

- `"anthropic-beta": optional array of AnthropicBeta`

  This endpoint is in beta: requests must send `managed-agents-2026-04-01` in this header.

  - `string`

  - `"computer-use-2024-10-22"`

  - `"computer-use-2025-01-24"`

  - `"output-128k-2025-02-19"`

  - `"mcp-client-2025-04-04"`

  - `"mcp-client-2025-11-20"`

  - `"dev-full-thinking-2025-05-14"`

  - `"interleaved-thinking-2025-05-14"`

  - `"code-execution-2025-05-22"`

  - `"context-1m-2025-08-07"`

  - `"context-management-2025-06-27"`

  - `"model-context-window-exceeded-2025-08-26"`

  - `"fast-mode-2026-02-01"`

  - `"output-300k-2026-03-24"`

  - `"user-profiles-2026-03-24"`

  - `"user-profiles-2026-08-18"`

  - `"user-profiles-2026-09-04"`

  - `"advisor-tool-2026-03-01"`

  - `"managed-agents-2026-04-01"`

  - `"dreaming-2026-04-21"`

  - `"thinking-token-count-2026-05-13"`

  - `"server-side-fallback-2026-06-01"`

  - `"server-side-fallback-2026-07-01"`

  - `"fallback-credit-2026-06-01"`

  - `"fallback-credit-2026-07-01"`

  - `"agent-memory-2026-07-22"`

  - `"mid-conversation-tool-changes-2026-07-01"`

  - `"compact-2026-01-12"`

  - `"computer-use-2025-11-24"`

  - `"mcp-tunnels-2026-06-22"`

  - `"structured-outputs-2025-11-13"`

  - `"task-budgets-2026-03-13"`

  - `"thinking-display-updates-2026-08-18"`

  - `"mid-conversation-output-config-2026-07-01"`

  - `"thinking-binding-controls-2026-08-01"`

  - `"mid-conversation-system-clear-at-2026-08-21"`

  - `"compact-2026-09-04"`

  - `"inline-tools-2026-09-15"`

  - `"mcp-client-2026-09-15"`

  - `"ce-plugins-2026-09-01"`

  - `"spend-limit-reads-2026-09-26"`

  - `"telemetry-destinations-2026-08-11"`

  - `"webhooks-2026-10-07"`

  - `"admin-user-sign-out-2026-10-08"`

  - `"message-threads-2026-08-12"`

  - `"analytics-usage-cost-2026-08-24"`

  - `"experimental-claude-tag-2026-10-21"`

  - `"admin-ip-allowlist-2026-10-22"`

  - `"ce-claude-code-managed-settings-2026-10-06"`

  - `"ce-connectors-2026-09-16"`

  - `"ce-project-tags-2026-10-09"`

  - `"efs-2026-10-01"`

  - `"google-managed-data-controls-2026-09-01"`

  - `"mcp-client-2026-11-21"`

  - `"platform-efs-attestation-2026-11-05"`

  - `"resumption-2026-10-08"`

  - `"thinking-display-titles-2026-12-01"`

  - `"user-profiles-billing-2026-10-01"`

#### Returns

- `BetaManagedAgentsStreamBedrockSessionEvents = BetaManagedAgentsBedrockUserMessageEvent or BetaManagedAgentsBedrockUserInterruptEvent or BetaManagedAgentsBedrockUserToolConfirmationEvent or 36 more`

  Server-sent event in the session stream.

  - `BetaManagedAgentsBedrockUserMessageEvent object`

    A user message event in the session conversation.

    - `type: "user.message"`

    - `id: string`

      Unique identifier for this event.

      pattern: ^sevt_(local_)?01[1-9A-HJ-NP-Za-km-z]{22}$

    - `content: array of BetaManagedAgentsTextBlock or BetaManagedAgentsImageBlock or BetaManagedAgentsDocumentBlock or BetaManagedAgentsRedactedBlock`

      Array of content blocks comprising the user message.

      - `BetaManagedAgentsTextBlock object`

        Regular text content.

        - `type: "text"`

        - `text: string`

          The text content.

          minLength: 1

      - `BetaManagedAgentsImageBlock object`

        Image content specified directly as base64 data or as a reference via a URL.

        - `type: "image"`

        - `source: BetaManagedAgentsBase64ImageSource or BetaManagedAgentsURLImageSource or BetaManagedAgentsFileImageSource`

          The source of the image data.

          - `BetaManagedAgentsBase64ImageSource object`

            Base64-encoded image data.

            - `type: "base64"`

            - `data: string`

              Base64-encoded image data.

              minLength: 1

            - `media_type: string`

              MIME type of the image (e.g., "image/png", "image/jpeg", "image/gif", "image/webp").

              minLength: 1

          - `BetaManagedAgentsURLImageSource object`

            Image referenced by URL.

            - `type: "url"`

            - `url: string`

              URL of the image to fetch.

              minLength: 1

          - `BetaManagedAgentsFileImageSource object`

            Image referenced by file ID.

            - `type: "file"`

            - `file_id: string`

              ID of a previously uploaded file.

              minLength: 1

      - `BetaManagedAgentsDocumentBlock object`

        Document content, either specified directly as base64 data, as text, or as a reference via a URL.

        - `type: "document"`

        - `source: BetaManagedAgentsBase64DocumentSource or BetaManagedAgentsPlainTextDocumentSource or BetaManagedAgentsURLDocumentSource or BetaManagedAgentsFileDocumentSource`

          The source of the document data.

          - `BetaManagedAgentsBase64DocumentSource object`

            Base64-encoded document data.

            - `type: "base64"`

            - `data: string`

              Base64-encoded document data.

              minLength: 1

            - `media_type: string`

              MIME type of the document (e.g., "application/pdf").

              minLength: 1

          - `BetaManagedAgentsPlainTextDocumentSource object`

            Plain text document content.

            - `type: "text"`

            - `data: string`

              The plain text content.

              minLength: 1

            - `media_type: "text/plain"`

              MIME type of the text content. Must be "text/plain".

          - `BetaManagedAgentsURLDocumentSource object`

            Document referenced by URL.

            - `type: "url"`

            - `url: string`

              URL of the document to fetch.

              minLength: 1

          - `BetaManagedAgentsFileDocumentSource object`

            Document referenced by file ID.

            - `type: "file"`

            - `file_id: string`

              ID of a previously uploaded file.

              minLength: 1

        - `context: optional string or null`

          Additional context about the document for the model.

        - `title: optional string or null`

          The title of the document.

      - `BetaManagedAgentsRedactedBlock object`

        Placeholder for content withheld by Anthropic model policy.

        - `type: "redacted"`

    - `sent_by: BetaManagedAgentsCallerIdentity or null`

      The caller that sent this event. Null when no sender was recorded.

      - `BetaManagedAgentsPersonActor object`

        A person who signed in through an identity provider.

        - `type: "person_actor"`

        - `issuer: string`

          The person's identity provider.

          maxLength: 512

        - `subject: string`

          The person's subject at that identity provider.

          maxLength: 1024

      - `BetaManagedAgentsRoleActor object`

        An IAM role.

        - `type: "role_actor"`

        - `arn: string`

          The IAM role's ARN.

          maxLength: 768

        - `role_id: string`

          The IAM role's unique ID.

          maxLength: 128

      - `BetaManagedAgentsIAMUserActor object`

        An IAM user.

        - `type: "iam_user_actor"`

        - `arn: string`

          The IAM user's ARN at the time of the request. Renaming the user changes its ARN and not its ID.

          maxLength: 768

        - `iam_user_id: string`

          The IAM user's unique ID.

          maxLength: 128

      - `BetaManagedAgentsRootUserActor object`

        The root user of an AWS account.

        - `type: "root_user_actor"`

        - `arn: string`

          The root user's ARN.

          maxLength: 768

    - `processed_at: optional string`

      Timestamp when the agent finished processing this message. Omitted while the event is queued.

      format: date-time

  - `BetaManagedAgentsBedrockUserInterruptEvent object`

    An interrupt event that pauses agent execution and returns control to the user.

    - `type: "user.interrupt"`

    - `id: string`

      Unique identifier for this event.

      pattern: ^sevt_(local_)?01[1-9A-HJ-NP-Za-km-z]{22}$

    - `sent_by: BetaManagedAgentsCallerIdentity or null`

      The caller that sent this event. Null when no sender was recorded.

    - `processed_at: optional string`

      Timestamp when the interrupt was processed. Omitted while the event is queued.

      format: date-time

    - `session_thread_id: optional string`

      If absent, interrupts every non-archived thread in a multiagent session (or the primary alone in a single-agent session). If present, interrupts only the named thread.

      pattern: ^sthr_(local_)?01[1-9A-HJ-NP-Za-km-z]{22}$

  - `BetaManagedAgentsBedrockUserToolConfirmationEvent object`

    A tool confirmation event that approves or denies a pending tool execution.

    - `type: "user.tool_confirmation"`

    - `id: string`

      Unique identifier for this event.

      pattern: ^sevt_(local_)?01[1-9A-HJ-NP-Za-km-z]{22}$

    - `result: "allow" or "deny"`

      The confirmation result: 'allow' or 'deny'.

      - `"allow"`

      - `"deny"`

    - `sent_by: BetaManagedAgentsCallerIdentity or null`

      The caller that sent this event. Null when no sender was recorded.

    - `tool_use_id: string`

      The id of the `agent.tool_use`, `agent.mcp_tool_use` or `agent.custom_tool_use` event this confirmation answers. That event has `evaluated_permission` `ask`. A `session.status_idle` event's `stop_reason.event_ids` field can also list the id, but that event can come much later, or never.

      pattern: ^(sevt_|toolu_)[A-Za-z0-9_-]+$

    - `deny_message: optional string`

      Message providing context for a 'deny' decision.

    - `processed_at: optional string`

      Timestamp when the confirmation was processed. Omitted while the event is queued.

      format: date-time

    - `session_thread_id: optional string`

      Set by the server to the subagent thread this confirmation was routed to. Omitted when it was routed to the primary thread.

      pattern: ^sthr_(local_)?01[1-9A-HJ-NP-Za-km-z]{22}$

  - `BetaManagedAgentsBedrockUserCustomToolResultEvent object`

    Event sent by the client providing the result of a custom tool execution.

    - `type: "user.custom_tool_result"`

    - `id: string`

      Unique identifier for this event.

      pattern: ^sevt_(local_)?01[1-9A-HJ-NP-Za-km-z]{22}$

    - `custom_tool_use_id: string`

      The id of the `agent.custom_tool_use` event this result corresponds to. A `session.status_idle` event's `stop_reason.event_ids` field can also list the id, but that event can come much later, or never.

    - `sent_by: BetaManagedAgentsCallerIdentity or null`

      The caller that sent this event. Null when no sender was recorded.

    - `content: optional array of BetaManagedAgentsTextBlock or BetaManagedAgentsImageBlock or BetaManagedAgentsDocumentBlock or BetaManagedAgentsSearchResultBlock`

      The result content returned by the tool.

      - `BetaManagedAgentsTextBlock object`

        Regular text content.

      - `BetaManagedAgentsImageBlock object`

        Image content specified directly as base64 data or as a reference via a URL.

      - `BetaManagedAgentsDocumentBlock object`

        Document content, either specified directly as base64 data, as text, or as a reference via a URL.

      - `BetaManagedAgentsSearchResultBlock object`

        A block containing a web search result.

        - `type: "search_result"`

        - `citations: BetaManagedAgentsSearchResultCitations`

          Citation settings for this search result.

          - `enabled: boolean`

            Whether citations are enabled for this search result.

        - `content: array of BetaManagedAgentsSearchResultContent`

          Array of text content blocks from the search result.

          - `type: "text"`

          - `text: string`

            The text content.

            minLength: 1

        - `source: string`

          The URL source of the search result.

          minLength: 1

        - `title: string`

          The title of the search result.

          minLength: 1

    - `is_error: optional boolean`

      Whether the tool execution resulted in an error.

    - `processed_at: optional string`

      Timestamp when this result was processed. Omitted while the event is queued.

      format: date-time

    - `session_thread_id: optional string`

      Set by the server to the subagent thread this result was routed to. Omitted when it was routed to the primary thread.

      pattern: ^sthr_(local_)?01[1-9A-HJ-NP-Za-km-z]{22}$

  - `BetaManagedAgentsBedrockUserDefineOutcomeEvent object`

    A stored `user.define_outcome` event. It holds the server-generated `outcome_id` that the `span.outcome_evaluation_*` events reference. Amazon Bedrock does not support outcomes: a request that sends this event fails with a 400 error. When the error has details, `error.details.error_code` is `feature_unsupported_on_platform`.

    - `type: "user.define_outcome"`

    - `id: string`

      Unique identifier for this event.

      pattern: ^sevt_(local_)?01[1-9A-HJ-NP-Za-km-z]{22}$

    - `description: string`

      What the agent should produce. Copied from the input event.

    - `max_iterations: number or null`

      Evaluate-then-revise cycles before giving up. Null when the input event set none.

      format: int32

    - `outcome_id: string`

      Server-generated `outc_` ID for this outcome. Referenced by `span.outcome_evaluation_*` events and the session's `outcome_evaluations` list.

      pattern: ^outc_(local_)?01[1-9A-HJ-NP-Za-km-z]{22}$

    - `processed_at: string`

      The arrival time while the outcome waits, then the time the server processed the event.

      format: date-time

    - `rubric: BetaManagedAgentsFileRubric or BetaManagedAgentsTextRubric`

      How to grade the outcome.

      - `BetaManagedAgentsFileRubric object`

        Rubric referenced by a file uploaded via the Files API.

        - `type: "file"`

        - `file_id: string`

          ID of the rubric file.

      - `BetaManagedAgentsTextRubric object`

        Rubric content provided inline as text.

        - `type: "text"`

        - `content: string`

          Rubric content. Plain text or markdown — the grader treats it as freeform text.

    - `sent_by: BetaManagedAgentsCallerIdentity or null`

      The caller that sent this event. Null when no sender was recorded.

  - `BetaManagedAgentsUserToolResultEvent object`

    Event sent by the client providing the result of an agent-toolset tool execution. Only valid on `self_hosted` environments, where sandbox-routed tools are executed by the client rather than the server.

    - `type: "user.tool_result"`

    - `id: string`

      Unique identifier for this event.

    - `tool_use_id: string`

      The id of the `agent.tool_use` event this result corresponds to, which can be found in the last `session.status_idle` [event's](https://platform.claude.com/docs/en/api/beta/sessions/events/list?sdk=http#beta_managed_agents_session_requires_action.event_ids) `stop_reason.event_ids` field. If the session has `async_tools` enabled, the session may never enter the idle state, so watch for `agent.tool_use` events and not session status. Run a call only if its `evaluated_permission` is `allow`, or after a `user.tool_confirmation` allows it.

    - `content: optional array of BetaManagedAgentsTextBlock or BetaManagedAgentsImageBlock or BetaManagedAgentsDocumentBlock or BetaManagedAgentsSearchResultBlock`

      The result content returned by the tool.

      - `BetaManagedAgentsTextBlock object`

        Regular text content.

      - `BetaManagedAgentsImageBlock object`

        Image content specified directly as base64 data or as a reference via a URL.

      - `BetaManagedAgentsDocumentBlock object`

        Document content, either specified directly as base64 data, as text, or as a reference via a URL.

      - `BetaManagedAgentsSearchResultBlock object`

        A block containing a web search result.

    - `is_error: optional boolean or null`

      Whether the tool execution resulted in an error.

    - `processed_at: optional string or null`

      Timestamp when this result was processed.

      format: date-time

    - `session_thread_id: optional string or null`

      Set by the server to the subagent thread this result was routed to. Omitted when it was routed to the primary thread.

  - `BetaManagedAgentsBedrockSystemMessageEvent object`

    A mid-conversation system message event. Carries system-role content that is appended to the session as a `role: "system"` turn.

    - `type: "system.message"`

    - `id: string`

      Unique identifier for this event.

      pattern: ^sevt_(local_)?01[1-9A-HJ-NP-Za-km-z]{22}$

    - `content: array of BetaManagedAgentsSystemContentBlock`

      System content blocks. Text-only.

      - `type: "text"`

      - `text: string`

        The text content.

        minLength: 1

    - `sent_by: BetaManagedAgentsCallerIdentity or null`

      The caller that sent this event. Null when no sender was recorded.

    - `processed_at: optional string`

      Timestamp when this system message was processed. Omitted while the event is queued.

      format: date-time

  - `BetaManagedAgentsAgentCustomToolUseEvent object`

    Event emitted when the agent calls a custom tool. When `evaluated_permission` is present, act on it as soon as this event arrives, without waiting for `session.status_idle`: on `allow`, run the tool and send `user.custom_tool_result`; on `ask`, send `user.tool_confirmation`; on `deny`, do not run the tool. The session stays `running` while it has other work to do, so an idle event for this call can come much later, or never. When `evaluated_permission` is absent, no decision is shown and the server may have refused the call: run it only once a `session.status_idle` lists its id in `stop_reason.event_ids`, even if that takes a long time or never happens. In either case, the server can close a call before the client answers it, for example at an interrupt: a result for this event's id that the client did not send then appears on the thread that made the call. The call is then over: do not start the tool, stop it if it is running, and send nothing more for this id.

    - `type: "agent.custom_tool_use"`

    - `id: string`

      Unique identifier for this event.

    - `input: map[unknown]`

      Input parameters for the tool call.

    - `name: string`

      Name of the custom tool being called.

    - `processed_at: string`

      Timestamp when this tool use was processed.

      format: date-time

    - `evaluated_permission: optional BetaManagedAgentsAgentEvaluatedPermission`

      The server's permission decision for this call. allow: the call waits for the client to run the tool and send `user.custom_tool_result`. ask: the call waits for a `user.tool_confirmation` naming this event's id; if the client allows the call, it then runs the tool and sends `user.custom_tool_result` for the same id, and no new `agent.custom_tool_use` event comes for it. deny: the call is not for the client to run; the server closes it with an error result itself, and any result the client sends for this id has no effect. Can be absent, for example on events recorded before custom tools carried a permission policy. An absent value is not a decision, and the server may have refused the call: run such a call only once a `session.status_idle` lists its id in `stop_reason.event_ids`. If `evaluated_permission` is present, do not wait for an idle event.

      - `"allow"`

      - `"ask"`

      - `"deny"`

    - `evaluation: optional BetaManagedAgentsAgentToolEvaluation`

      Which resolved permission_policy produced evaluated_permission: always_allow, always_ask, or auto (with the server's per-invocation judgement). Absent when evaluated_permission is absent, and when the server refused the call before any policy applied (for example, the tool was removed from the session); such a refusal has evaluated_permission deny.

      - `BetaManagedAgentsAgentToolEvaluationAlwaysAllow object`

        The resolved permission_policy was always_allow; accompanies evaluated_permission "allow".

        - `type: "always_allow"`

      - `BetaManagedAgentsAgentToolEvaluationAlwaysAsk object`

        The resolved permission_policy was always_ask; accompanies evaluated_permission "ask".

        - `type: "always_ask"`

      - `BetaManagedAgentsAgentToolEvaluationAuto object`

        The resolved permission_policy was auto: the server judged this invocation individually.

        - `type: "auto"`

        - `evaluated_permission: BetaManagedAgentsAgentAutoEvaluatedPermission`

          The server's judgement for this invocation.

          - `BetaManagedAgentsAgentAutoEvaluatedPermissionAllow object`

            The server judged the invocation safe to execute without client approval.

            - `type: "allow"`

          - `BetaManagedAgentsAgentAutoEvaluatedPermissionAsk object`

            The server reached no judgement; the invocation is held for client approval.

            - `type: "ask"`

            - `reason_code: string`

              The judgement's grounds in registry-bound terms, for client branching and audit rather than end-user display. Open registry; currently "indeterminate" (no judgement was reached). Clients must tolerate values outside this set.

              maxLength: 64

          - `BetaManagedAgentsAgentAutoEvaluatedPermissionDeny object`

            The server judged the invocation high-risk, or reached no judgement and did not hold it for client approval (for example, because the organization is out of credits or has reached a spend limit): it is not executed, and an error tool result is appended in its place.

            - `type: "deny"`

            - `reason_code: string`

              The judgement's grounds in registry-bound terms. Open registry; currently "high_risk" (judged high-risk; the call does not run) and "indeterminate" (no judgement was reached; the call does not run). Clients must tolerate values outside this set.

              maxLength: 64

    - `session_thread_id: optional string or null`

      When set, this event was cross-posted from a subagent's thread to surface its custom tool use on the primary thread's stream. Empty on the thread's own events. Informational only: the server routes the matching `user.custom_tool_result` by `custom_tool_use_id`, so clients do not send it back.

  - `BetaManagedAgentsAgentMessageEvent object`

    An agent response event in the session conversation.

    - `type: "agent.message"`

    - `id: string`

      Unique identifier for this event.

    - `content: array of BetaManagedAgentsTextBlock or BetaManagedAgentsRedactedBlock`

      Array of text blocks comprising the agent response.

      - `BetaManagedAgentsTextBlock object`

        Regular text content.

      - `BetaManagedAgentsRedactedBlock object`

        Placeholder for content withheld by Anthropic model policy.

    - `processed_at: string`

      Timestamp when this response was generated.

      format: date-time

  - `BetaManagedAgentsAgentThinkingEvent object`

    Indicates the agent is making forward progress via extended thinking. A progress signal, not a content carrier.

    - `type: "agent.thinking"`

    - `id: string`

      Unique identifier for this event.

    - `processed_at: string`

      Timestamp when this thinking was produced.

      format: date-time

  - `BetaManagedAgentsAgentMCPToolUseEvent object`

    Event emitted when the agent invokes a tool provided by an MCP server.

    - `type: "agent.mcp_tool_use"`

    - `id: string`

      Unique identifier for this event.

    - `input: map[unknown]`

      Input parameters for the tool call.

    - `mcp_server_name: string`

      Name of the MCP server providing the tool.

    - `name: string`

      Name of the MCP tool being used.

    - `processed_at: string`

      Timestamp when this event was processed.

      format: date-time

    - `evaluated_permission: optional BetaManagedAgentsAgentEvaluatedPermission`

      The evaluated permission policy for this tool invocation.

    - `evaluation: optional BetaManagedAgentsAgentToolEvaluation`

      Which resolved permission_policy produced evaluated_permission: always_allow, always_ask, or auto (with the server's per-invocation judgement). Absent only when the server refused the call before any policy applied (for example, the named tool is not enabled in the session); such a refusal has evaluated_permission deny. An event recorded before this field existed reads as the arm its evaluated_permission implies (always_allow for allow, always_ask for ask).

    - `session_thread_id: optional string or null`

      When set, this event was cross-posted from a subagent's thread to surface its permission request on the primary thread's stream. Empty on the thread's own events. Informational only: the server routes the matching `user.tool_confirmation` by `tool_use_id`, so clients do not send it back.

  - `BetaManagedAgentsBedrockAgentMCPToolResultEvent object`

    Event representing the result of an MCP tool execution.

    - `type: "agent.mcp_tool_result"`

    - `id: string`

      Unique identifier for this event.

      pattern: ^sevt_(local_)?01[1-9A-HJ-NP-Za-km-z]{22}$

    - `content: array of BetaManagedAgentsTextBlock or BetaManagedAgentsImageBlock or BetaManagedAgentsDocumentBlock or BetaManagedAgentsSearchResultBlock`

      The result content returned by the tool.

      - `BetaManagedAgentsTextBlock object`

        Regular text content.

      - `BetaManagedAgentsImageBlock object`

        Image content specified directly as base64 data or as a reference via a URL.

      - `BetaManagedAgentsDocumentBlock object`

        Document content, either specified directly as base64 data, as text, or as a reference via a URL.

      - `BetaManagedAgentsSearchResultBlock object`

        A block containing a web search result.

    - `is_error: boolean`

      Whether the tool execution resulted in an error.

    - `mcp_tool_use_id: string`

      The id of the `agent.mcp_tool_use` event this result corresponds to.

      pattern: ^sevt_(local_)?01[1-9A-HJ-NP-Za-km-z]{22}$

    - `processed_at: string or null`

      Timestamp when this event was processed. Null while the result is queued.

      format: date-time

  - `BetaManagedAgentsAgentToolUseEvent object`

    Event emitted when the agent invokes a built-in agent tool.

    - `type: "agent.tool_use"`

    - `id: string`

      Unique identifier for this event.

    - `input: map[unknown]`

      Input parameters for the tool call.

    - `name: string`

      Name of the agent tool being used.

    - `processed_at: string`

      Timestamp when this event was processed.

      format: date-time

    - `evaluated_permission: optional BetaManagedAgentsAgentEvaluatedPermission`

      The evaluated permission policy for this tool invocation.

    - `evaluation: optional BetaManagedAgentsAgentToolEvaluation`

      Which resolved permission_policy produced evaluated_permission: always_allow, always_ask, or auto (with the server's per-invocation judgement). Absent only when the server refused the call before any policy applied (for example, the named tool is not enabled in the session); such a refusal has evaluated_permission deny. An event recorded before this field existed reads as the arm its evaluated_permission implies (always_allow for allow, always_ask for ask).

    - `session_thread_id: optional string or null`

      When set, this event was cross-posted from a subagent's thread to surface its permission request on the primary thread's stream. Empty on the thread's own events. Informational only: the server routes the matching `user.tool_confirmation` or `user.tool_result` by `tool_use_id`, so clients do not send it back.

  - `BetaManagedAgentsBedrockAgentToolResultEvent object`

    The result of a tool call that the service ran or ended itself, such as a memory tool call, or a built-in tool call that was interrupted or denied. A call that goes to the sandbox normally gets a `user.tool_result` event instead, even when the sandbox does not start or stops answering. Clients cannot send either event.

    - `type: "agent.tool_result"`

    - `id: string`

      Unique identifier for this event.

      pattern: ^sevt_(local_)?01[1-9A-HJ-NP-Za-km-z]{22}$

    - `content: array of BetaManagedAgentsTextBlock or BetaManagedAgentsImageBlock or BetaManagedAgentsDocumentBlock or BetaManagedAgentsSearchResultBlock`

      The result content returned by the tool.

      - `BetaManagedAgentsTextBlock object`

        Regular text content.

      - `BetaManagedAgentsImageBlock object`

        Image content specified directly as base64 data or as a reference via a URL.

      - `BetaManagedAgentsDocumentBlock object`

        Document content, either specified directly as base64 data, as text, or as a reference via a URL.

      - `BetaManagedAgentsSearchResultBlock object`

        A block containing a web search result.

    - `is_error: boolean`

      Whether the tool execution resulted in an error.

    - `processed_at: string or null`

      Timestamp when this event was processed. Null while the result is queued.

      format: date-time

    - `tool_use_id: string`

      The id of the `agent.tool_use` event this result corresponds to.

      pattern: ^sevt_(local_)?01[1-9A-HJ-NP-Za-km-z]{22}$

  - `BetaManagedAgentsAgentThreadMessageReceivedEvent object`

    Delivery event written to the target thread's input stream when an agent-to-agent message arrives.

    - `type: "agent.thread_message_received"`

    - `id: string`

      Unique identifier for this event.

    - `content: array of BetaManagedAgentsTextBlock or BetaManagedAgentsImageBlock or BetaManagedAgentsDocumentBlock or BetaManagedAgentsRedactedBlock`

      Message content blocks.

      - `BetaManagedAgentsTextBlock object`

        Regular text content.

      - `BetaManagedAgentsImageBlock object`

        Image content specified directly as base64 data or as a reference via a URL.

      - `BetaManagedAgentsDocumentBlock object`

        Document content, either specified directly as base64 data, as text, or as a reference via a URL.

      - `BetaManagedAgentsRedactedBlock object`

        Placeholder for content withheld by Anthropic model policy.

    - `from_session_thread_id: string`

      Public `sthr_` ID of the thread that sent the message.

    - `processed_at: string`

      Timestamp when the message was received.

      format: date-time

    - `from_agent_name: optional string or null`

      Name of the callable agent this message came from. Absent when received from the primary agent.

  - `BetaManagedAgentsAgentThreadMessageSentEvent object`

    Observability event emitted to the sender's output stream when an agent-to-agent message is sent.

    - `type: "agent.thread_message_sent"`

    - `id: string`

      Unique identifier for this event.

    - `content: array of BetaManagedAgentsTextBlock or BetaManagedAgentsImageBlock or BetaManagedAgentsDocumentBlock or BetaManagedAgentsRedactedBlock`

      Message content blocks.

      - `BetaManagedAgentsTextBlock object`

        Regular text content.

      - `BetaManagedAgentsImageBlock object`

        Image content specified directly as base64 data or as a reference via a URL.

      - `BetaManagedAgentsDocumentBlock object`

        Document content, either specified directly as base64 data, as text, or as a reference via a URL.

      - `BetaManagedAgentsRedactedBlock object`

        Placeholder for content withheld by Anthropic model policy.

    - `processed_at: string`

      Timestamp when the message was sent.

      format: date-time

    - `to_session_thread_id: string`

      Public `sthr_` ID of the thread the message was sent to.

    - `to_agent_name: optional string or null`

      Name of the callable agent this message was sent to. Absent when sent to the primary agent.

  - `BetaManagedAgentsAgentThreadContextCompactedEvent object`

    Indicates that context compaction (summarization) occurred during the session.

    - `type: "agent.thread_context_compacted"`

    - `id: string`

      Unique identifier for this event.

    - `processed_at: string`

      Timestamp when compaction was processed.

      format: date-time

  - `BetaManagedAgentsBedrockSessionErrorEvent object`

    An error event indicating a problem occurred during session execution.

    - `type: "session.error"`

    - `id: string`

      Unique identifier for this event.

      pattern: ^sevt_(local_)?01[1-9A-HJ-NP-Za-km-z]{22}$

    - `error: BetaManagedAgentsUnknownErrorObject or BetaManagedAgentsModelOverloadedErrorObject or BetaManagedAgentsModelRateLimitedErrorObject or 11 more`

      - `BetaManagedAgentsUnknownErrorObject object`

        An unknown or unexpected error occurred during session execution. A fallback variant; clients that don't recognize a new error code can match on `retry_status` and `message` alone.

        - `type: "unknown_error"`

        - `message: string`

          Human-readable error description.

        - `retry_status: BetaManagedAgentsRetryStatusRetrying or BetaManagedAgentsRetryStatusExhausted or BetaManagedAgentsRetryStatusTerminal`

          What the client should do next.

          - `BetaManagedAgentsRetryStatusRetrying object`

            The server is retrying automatically. Client should wait; the same error type may fire again as retrying, then once as exhausted when the retry budget runs out.

            - `type: "retrying"`

          - `BetaManagedAgentsRetryStatusExhausted object`

            This turn is dead and the session returns to idle. Client may send a new prompt. User messages that the agent has not yet read stay queued for a later turn. If the session has `async_tools` enabled, it can stay `running` with no time limit. The client can send a new prompt before it goes idle, which can end open tool calls. It can also go idle with `requires_action` if a tool call still waits on the client.

            - `type: "exhausted"`

          - `BetaManagedAgentsRetryStatusTerminal object`

            The session encountered a terminal error and will transition to `terminated` state.

            - `type: "terminal"`

      - `BetaManagedAgentsModelOverloadedErrorObject object`

        The model is currently overloaded. Emitted after automatic retries are exhausted.

        - `type: "model_overloaded_error"`

        - `message: string`

          Human-readable error description.

        - `retry_status: BetaManagedAgentsRetryStatusRetrying or BetaManagedAgentsRetryStatusExhausted or BetaManagedAgentsRetryStatusTerminal`

          What the client should do next.

          - `BetaManagedAgentsRetryStatusRetrying object`

            The server is retrying automatically. Client should wait; the same error type may fire again as retrying, then once as exhausted when the retry budget runs out.

          - `BetaManagedAgentsRetryStatusExhausted object`

            This turn is dead and the session returns to idle. Client may send a new prompt. User messages that the agent has not yet read stay queued for a later turn. If the session has `async_tools` enabled, it can stay `running` with no time limit. The client can send a new prompt before it goes idle, which can end open tool calls. It can also go idle with `requires_action` if a tool call still waits on the client.

          - `BetaManagedAgentsRetryStatusTerminal object`

            The session encountered a terminal error and will transition to `terminated` state.

      - `BetaManagedAgentsModelRateLimitedErrorObject object`

        The model request was rate-limited.

        - `type: "model_rate_limited_error"`

        - `message: string`

          Human-readable error description.

        - `retry_status: BetaManagedAgentsRetryStatusRetrying or BetaManagedAgentsRetryStatusExhausted or BetaManagedAgentsRetryStatusTerminal`

          What the client should do next.

          - `BetaManagedAgentsRetryStatusRetrying object`

            The server is retrying automatically. Client should wait; the same error type may fire again as retrying, then once as exhausted when the retry budget runs out.

          - `BetaManagedAgentsRetryStatusExhausted object`

            This turn is dead and the session returns to idle. Client may send a new prompt. User messages that the agent has not yet read stay queued for a later turn. If the session has `async_tools` enabled, it can stay `running` with no time limit. The client can send a new prompt before it goes idle, which can end open tool calls. It can also go idle with `requires_action` if a tool call still waits on the client.

          - `BetaManagedAgentsRetryStatusTerminal object`

            The session encountered a terminal error and will transition to `terminated` state.

      - `BetaManagedAgentsModelRequestFailedErrorObject object`

        A model request failed for a reason other than overload or rate-limiting.

        - `type: "model_request_failed_error"`

        - `message: string`

          Human-readable error description.

        - `retry_status: BetaManagedAgentsRetryStatusRetrying or BetaManagedAgentsRetryStatusExhausted or BetaManagedAgentsRetryStatusTerminal`

          What the client should do next.

          - `BetaManagedAgentsRetryStatusRetrying object`

            The server is retrying automatically. Client should wait; the same error type may fire again as retrying, then once as exhausted when the retry budget runs out.

          - `BetaManagedAgentsRetryStatusExhausted object`

            This turn is dead and the session returns to idle. Client may send a new prompt. User messages that the agent has not yet read stay queued for a later turn. If the session has `async_tools` enabled, it can stay `running` with no time limit. The client can send a new prompt before it goes idle, which can end open tool calls. It can also go idle with `requires_action` if a tool call still waits on the client.

          - `BetaManagedAgentsRetryStatusTerminal object`

            The session encountered a terminal error and will transition to `terminated` state.

      - `BetaManagedAgentsMCPConnectionFailedErrorObject object`

        Failed to connect to an MCP server.

        - `type: "mcp_connection_failed_error"`

        - `mcp_server_name: string`

          Name of the MCP server that failed to connect.

        - `message: string`

          Human-readable error description.

        - `retry_status: BetaManagedAgentsRetryStatusRetrying or BetaManagedAgentsRetryStatusExhausted or BetaManagedAgentsRetryStatusTerminal`

          What the client should do next.

          - `BetaManagedAgentsRetryStatusRetrying object`

            The server is retrying automatically. Client should wait; the same error type may fire again as retrying, then once as exhausted when the retry budget runs out.

          - `BetaManagedAgentsRetryStatusExhausted object`

            This turn is dead and the session returns to idle. Client may send a new prompt. User messages that the agent has not yet read stay queued for a later turn. If the session has `async_tools` enabled, it can stay `running` with no time limit. The client can send a new prompt before it goes idle, which can end open tool calls. It can also go idle with `requires_action` if a tool call still waits on the client.

          - `BetaManagedAgentsRetryStatusTerminal object`

            The session encountered a terminal error and will transition to `terminated` state.

      - `BetaManagedAgentsMCPAuthenticationFailedErrorObject object`

        Authentication to an MCP server failed.

        - `type: "mcp_authentication_failed_error"`

        - `mcp_server_name: string`

          Name of the MCP server that failed authentication.

        - `message: string`

          Human-readable error description.

        - `retry_status: BetaManagedAgentsRetryStatusRetrying or BetaManagedAgentsRetryStatusExhausted or BetaManagedAgentsRetryStatusTerminal`

          What the client should do next.

          - `BetaManagedAgentsRetryStatusRetrying object`

            The server is retrying automatically. Client should wait; the same error type may fire again as retrying, then once as exhausted when the retry budget runs out.

          - `BetaManagedAgentsRetryStatusExhausted object`

            This turn is dead and the session returns to idle. Client may send a new prompt. User messages that the agent has not yet read stay queued for a later turn. If the session has `async_tools` enabled, it can stay `running` with no time limit. The client can send a new prompt before it goes idle, which can end open tool calls. It can also go idle with `requires_action` if a tool call still waits on the client.

          - `BetaManagedAgentsRetryStatusTerminal object`

            The session encountered a terminal error and will transition to `terminated` state.

      - `BetaManagedAgentsToolUseLimitReachedErrorObject object`

        The turn stopped at one of two limits on tool use, not because a request failed. One limit is on tool-use rounds (one model response that calls tools, plus running those tools, is one round). The other is on model responses in a row that each request a single tool call and are cut off by the model's output or context limit before the call is complete. None of those calls runs. `message` states the limit that applied. The thread goes idle with `stop_reason: retries_exhausted` (a child thread then terminates); the next `user.message` starts a new turn. If the session has `async_tools` enabled, the thread can stay `running` first. It can also go idle with `requires_action`, without terminating, if a tool call still waits on the client.

        - `type: "tool_use_limit_reached_error"`

        - `message: string`

          Human-readable error description.

        - `retry_status: BetaManagedAgentsRetryStatusRetrying or BetaManagedAgentsRetryStatusExhausted or BetaManagedAgentsRetryStatusTerminal`

          What the client should do next.

          - `BetaManagedAgentsRetryStatusRetrying object`

            The server is retrying automatically. Client should wait; the same error type may fire again as retrying, then once as exhausted when the retry budget runs out.

          - `BetaManagedAgentsRetryStatusExhausted object`

            This turn is dead and the session returns to idle. Client may send a new prompt. User messages that the agent has not yet read stay queued for a later turn. If the session has `async_tools` enabled, it can stay `running` with no time limit. The client can send a new prompt before it goes idle, which can end open tool calls. It can also go idle with `requires_action` if a tool call still waits on the client.

          - `BetaManagedAgentsRetryStatusTerminal object`

            The session encountered a terminal error and will transition to `terminated` state.

      - `BetaManagedAgentsCompactionLimitReachedErrorObject object`

        The turn stopped because the context was compacted the maximum number of times in a row without the model producing a message or a tool call, not because a request failed. The thread goes idle with `stop_reason: retries_exhausted` (a child thread then terminates); the next `user.message` starts a new turn. If the session has `async_tools` enabled, the thread can stay `running` first. It can also go idle with `requires_action`, without terminating, if a tool call still waits on the client.

        - `type: "compaction_limit_reached_error"`

        - `message: string`

          Human-readable error description.

        - `retry_status: BetaManagedAgentsRetryStatusRetrying or BetaManagedAgentsRetryStatusExhausted or BetaManagedAgentsRetryStatusTerminal`

          What the client should do next.

          - `BetaManagedAgentsRetryStatusRetrying object`

            The server is retrying automatically. Client should wait; the same error type may fire again as retrying, then once as exhausted when the retry budget runs out.

          - `BetaManagedAgentsRetryStatusExhausted object`

            This turn is dead and the session returns to idle. Client may send a new prompt. User messages that the agent has not yet read stay queued for a later turn. If the session has `async_tools` enabled, it can stay `running` with no time limit. The client can send a new prompt before it goes idle, which can end open tool calls. It can also go idle with `requires_action` if a tool call still waits on the client.

          - `BetaManagedAgentsRetryStatusTerminal object`

            The session encountered a terminal error and will transition to `terminated` state.

      - `BetaManagedAgentsS3AccessDeniedErrorObject object`

        S3 refused the sandbox's execution role, or the bucket does not belong to the account that created the session. No tool runs in the sandbox until it starts successfully.

        - `type: "s3_access_denied_error"`

        - `message: string`

          Human-readable error description.

        - `path: string or null`

          The `mount_path` of the entry that failed. Null when it could not be identified.

        - `retry_status: BetaManagedAgentsRetryStatusRetrying or BetaManagedAgentsRetryStatusExhausted or BetaManagedAgentsRetryStatusTerminal`

          What the client should do next. Always `exhausted`. Fix the cause before trying again. This error can end a running turn with the stop reason `retries_exhausted`. To retry, send a new message, which tries the mounts and copies again. Messages the session already accepted are kept, so do not send them again. If the session is already idle, it keeps its stop reason, and no `session.status_idle` event follows.

          - `BetaManagedAgentsRetryStatusRetrying object`

            The server is retrying automatically. Client should wait; the same error type may fire again as retrying, then once as exhausted when the retry budget runs out.

          - `BetaManagedAgentsRetryStatusExhausted object`

            This turn is dead and the session returns to idle. Client may send a new prompt. User messages that the agent has not yet read stay queued for a later turn. If the session has `async_tools` enabled, it can stay `running` with no time limit. The client can send a new prompt before it goes idle, which can end open tool calls. It can also go idle with `requires_action` if a tool call still waits on the client.

          - `BetaManagedAgentsRetryStatusTerminal object`

            The session encountered a terminal error and will transition to `terminated` state.

      - `BetaManagedAgentsS3NotFoundErrorObject object`

        The bucket of a mount, or the object of a copy, does not exist. No tool runs in the sandbox until it starts successfully.

        - `type: "s3_not_found_error"`

        - `message: string`

          Human-readable error description.

        - `path: string or null`

          The `mount_path` of the entry that failed. Null when it could not be identified.

        - `retry_status: BetaManagedAgentsRetryStatusRetrying or BetaManagedAgentsRetryStatusExhausted or BetaManagedAgentsRetryStatusTerminal`

          What the client should do next. Always `exhausted`. Fix the cause before trying again. This error can end a running turn with the stop reason `retries_exhausted`. To retry, send a new message, which tries the mounts and copies again. Messages the session already accepted are kept, so do not send them again. If the session is already idle, it keeps its stop reason, and no `session.status_idle` event follows.

          - `BetaManagedAgentsRetryStatusRetrying object`

            The server is retrying automatically. Client should wait; the same error type may fire again as retrying, then once as exhausted when the retry budget runs out.

          - `BetaManagedAgentsRetryStatusExhausted object`

            This turn is dead and the session returns to idle. Client may send a new prompt. User messages that the agent has not yet read stay queued for a later turn. If the session has `async_tools` enabled, it can stay `running` with no time limit. The client can send a new prompt before it goes idle, which can end open tool calls. It can also go idle with `requires_action` if a tool call still waits on the client.

          - `BetaManagedAgentsRetryStatusTerminal object`

            The session encountered a terminal error and will transition to `terminated` state.

      - `BetaManagedAgentsS3MountErrorObject object`

        A mount failed, and no more specific error type describes the cause. It can also be sent, with a null `path`, when the sandbox is not ready in time. No tool runs in the sandbox until it starts successfully.

        - `type: "s3_mount_error"`

        - `message: string`

          Human-readable error description.

        - `path: string or null`

          The `mount_path` of the entry that failed. Null when it could not be identified.

        - `retry_status: BetaManagedAgentsRetryStatusRetrying or BetaManagedAgentsRetryStatusExhausted or BetaManagedAgentsRetryStatusTerminal`

          What the client should do next. Always `exhausted`. Fix the cause, if there is one, before trying again. This error can end a running turn with the stop reason `retries_exhausted`. To retry, send a new message, which tries the mounts and copies again. Messages the session already accepted are kept, so do not send them again. If the session is already idle, it keeps its stop reason, and no `session.status_idle` event follows. If the sandbox stopped while a tool call was running and the retry fails too, create a new session.

          - `BetaManagedAgentsRetryStatusRetrying object`

            The server is retrying automatically. Client should wait; the same error type may fire again as retrying, then once as exhausted when the retry budget runs out.

          - `BetaManagedAgentsRetryStatusExhausted object`

            This turn is dead and the session returns to idle. Client may send a new prompt. User messages that the agent has not yet read stay queued for a later turn. If the session has `async_tools` enabled, it can stay `running` with no time limit. The client can send a new prompt before it goes idle, which can end open tool calls. It can also go idle with `requires_action` if a tool call still waits on the client.

          - `BetaManagedAgentsRetryStatusTerminal object`

            The session encountered a terminal error and will transition to `terminated` state.

      - `BetaManagedAgentsS3CopyErrorObject object`

        A copy failed, and no more specific error type describes the cause. An object over the `s3_object` size limits is one such cause. No tool runs in the sandbox until it starts successfully.

        - `type: "s3_copy_error"`

        - `message: string`

          Human-readable error description.

        - `path: string or null`

          The `mount_path` of the entry that failed. Null when it could not be identified.

        - `retry_status: BetaManagedAgentsRetryStatusRetrying or BetaManagedAgentsRetryStatusExhausted or BetaManagedAgentsRetryStatusTerminal`

          What the client should do next. Always `exhausted`. Fix the cause before trying again. This error can end a running turn with the stop reason `retries_exhausted`. To retry, send a new message, which tries the mounts and copies again. Messages the session already accepted are kept, so do not send them again. If the session is already idle, it keeps its stop reason, and no `session.status_idle` event follows.

          - `BetaManagedAgentsRetryStatusRetrying object`

            The server is retrying automatically. Client should wait; the same error type may fire again as retrying, then once as exhausted when the retry budget runs out.

          - `BetaManagedAgentsRetryStatusExhausted object`

            This turn is dead and the session returns to idle. Client may send a new prompt. User messages that the agent has not yet read stay queued for a later turn. If the session has `async_tools` enabled, it can stay `running` with no time limit. The client can send a new prompt before it goes idle, which can end open tool calls. It can also go idle with `requires_action` if a tool call still waits on the client.

          - `BetaManagedAgentsRetryStatusTerminal object`

            The session encountered a terminal error and will transition to `terminated` state.

      - `BetaManagedAgentsMountPathConflictErrorObject object`

        The `mount_path` of an `s3_mount` or `s3_object` is at, above, or under a mount the sandbox already holds. An `s3_object` under storage kept for this session alone, such as AgentCore session storage, is not a conflict. A retry cannot clear the conflict: create a new session with another path, or change the sandbox.

        - `type: "mount_path_conflict_error"`

        - `message: string`

          Human-readable error description.

        - `path: string or null`

          The `mount_path` of the entry that failed. Null when it could not be identified.

        - `retry_status: BetaManagedAgentsRetryStatusRetrying or BetaManagedAgentsRetryStatusExhausted or BetaManagedAgentsRetryStatusTerminal`

          What the client should do next. Always `exhausted`. Create a new session with another path, or change the sandbox. This error can end a running turn with the stop reason `retries_exhausted`. If the session is already idle, it keeps its stop reason, and no `session.status_idle` event follows.

          - `BetaManagedAgentsRetryStatusRetrying object`

            The server is retrying automatically. Client should wait; the same error type may fire again as retrying, then once as exhausted when the retry budget runs out.

          - `BetaManagedAgentsRetryStatusExhausted object`

            This turn is dead and the session returns to idle. Client may send a new prompt. User messages that the agent has not yet read stay queued for a later turn. If the session has `async_tools` enabled, it can stay `running` with no time limit. The client can send a new prompt before it goes idle, which can end open tool calls. It can also go idle with `requires_action` if a tool call still waits on the client.

          - `BetaManagedAgentsRetryStatusTerminal object`

            The session encountered a terminal error and will transition to `terminated` state.

      - `BetaManagedAgentsWorkingDirectoryErrorObject object`

        `working_directory` does not exist, and the user the session's tools run as may not create it. A retry cannot clear it: create a new session with another path, or change the sandbox.

        - `type: "working_directory_error"`

        - `message: string`

          Human-readable error description.

        - `path: string or null`

          The session's `working_directory`. Null when it could not be identified.

        - `retry_status: BetaManagedAgentsRetryStatusRetrying or BetaManagedAgentsRetryStatusExhausted or BetaManagedAgentsRetryStatusTerminal`

          What the client should do next. Always `exhausted`. Create a new session with another path, or change the sandbox. This error can end a running turn with the stop reason `retries_exhausted`. If the session is already idle, it keeps its stop reason, and no `session.status_idle` event follows.

          - `BetaManagedAgentsRetryStatusRetrying object`

            The server is retrying automatically. Client should wait; the same error type may fire again as retrying, then once as exhausted when the retry budget runs out.

          - `BetaManagedAgentsRetryStatusExhausted object`

            This turn is dead and the session returns to idle. Client may send a new prompt. User messages that the agent has not yet read stay queued for a later turn. If the session has `async_tools` enabled, it can stay `running` with no time limit. The client can send a new prompt before it goes idle, which can end open tool calls. It can also go idle with `requires_action` if a tool call still waits on the client.

          - `BetaManagedAgentsRetryStatusTerminal object`

            The session encountered a terminal error and will transition to `terminated` state.

    - `processed_at: string`

      Timestamp when the error occurred.

      format: date-time

  - `BetaManagedAgentsSessionStatusRescheduledEvent object`

    Indicates the session is recovering from an error state and is rescheduled for execution.

    - `type: "session.status_rescheduled"`

    - `id: string`

      Unique identifier for this event.

    - `processed_at: string`

      Timestamp of status change.

      format: date-time

  - `BetaManagedAgentsSessionStatusRunningEvent object`

    Indicates the session is actively running and the agent is working.

    - `type: "session.status_running"`

    - `id: string`

      Unique identifier for this event.

    - `processed_at: string`

      Timestamp of status change.

      format: date-time

  - `BetaManagedAgentsSessionStatusIdleEvent object`

    Indicates the agent has paused and is awaiting user input.

    - `type: "session.status_idle"`

    - `id: string`

      Unique identifier for this event.

    - `processed_at: string`

      Timestamp of status change.

      format: date-time

    - `stop_details: BetaManagedAgentsSessionRefusalStopDetails or null`

      Structured information about why the session stopped. `null` when there is nothing more to report.

      - `type: "refusal"`

      - `category: "cyber" or "bio" or "frontier_llm" or 3 more or null`

        The policy category that triggered the refusal, or `null` when there is no named category. New values can be added over time.

        - `"cyber"`

        - `"bio"`

        - `"frontier_llm"`

        - `"reasoning_extraction"`

        - `"general_harms"`

        - `"cryptanalysis"`

      - `explanation: string or null`

        Human-readable explanation of the refusal, or `null` when none is available. The wording can change, so do not parse it.

    - `stop_reason: BetaManagedAgentsSessionEndTurn or BetaManagedAgentsSessionRequiresAction or BetaManagedAgentsSessionRetriesExhausted or 2 more`

      - `BetaManagedAgentsSessionEndTurn object`

        The agent completed its turn naturally and is ready for the next user message.

        - `type: "end_turn"`

      - `BetaManagedAgentsSessionRequiresAction object`

        The agent is idle waiting on one or more blocking user-input events (tool confirmation, custom tool result, etc.). Resolving all of them transitions the session back to running. If the session has `async_tools` enabled, it can also go back to running after some of them are resolved, after an accepted `user.message`, or with no input from the client.

        - `type: "requires_action"`

        - `event_ids: array of string`

          The ids of events the agent is blocked on. Resolving fewer than all re-emits `session.status_idle` with the remainder. If the session has `async_tools` enabled, it can go to `running` first, and the next idle event can list other ids. Several idle events can list the same id, so execute each call only once.

      - `BetaManagedAgentsSessionRetriesExhausted object`

        The turn ended because repeated errors exhausted the retry budget or an error escalated to `retry_status: 'exhausted'`.

        - `type: "retries_exhausted"`

      - `BetaManagedAgentsSessionBudgetReached object`

        The agent stopped because the session's tracked list cost reached its budget, or because its usage includes a model with no list price (which the budget cannot measure). Raise the budget to continue — or, if raising is rejected because a model has no list price, remove the budget.

        - `type: "budget_reached"`

      - `BetaManagedAgentsSessionRefusal object`

        The turn ended because the model's response was refused, for example by a safety classifier.

        - `type: "refusal"`

  - `BetaManagedAgentsSessionStatusTerminatedEvent object`

    Indicates the session has terminated, either due to an error or completion.

    - `type: "session.status_terminated"`

    - `id: string`

      Unique identifier for this event.

    - `processed_at: string`

      Timestamp of status change.

      format: date-time

  - `BetaManagedAgentsSessionThreadCreatedEvent object`

    Emitted when a child thread is created. Written to the parent thread's output stream so clients observing the session see child creation.

    - `type: "session.thread_created"`

    - `id: string`

      Unique identifier for this event.

    - `agent_name: string`

      Name of the callable agent the thread runs.

    - `processed_at: string`

      Timestamp when the thread was created.

      format: date-time

    - `session_thread_id: string`

      Public `sthr_` ID of the newly created thread.

    - `workflow_run_id: string or null`

      Identifier of the workflow run that created the thread, or `null` for any other thread.

  - `BetaManagedAgentsSessionThreadStatusRunningEvent object`

    A session thread has begun executing. Emitted on the thread's own stream and cross-posted to the primary stream for child threads.

    - `type: "session.thread_status_running"`

    - `id: string`

      Unique identifier for this event.

    - `agent_name: string`

      Name of the agent the thread runs.

    - `processed_at: string`

      Timestamp of the status transition.

      format: date-time

    - `session_thread_id: string`

      Public sthr_ ID of the thread that started running.

  - `BetaManagedAgentsSessionThreadStatusIdleEvent object`

    A session thread has yielded and is awaiting input. Emitted on the thread's own stream and cross-posted to the primary stream for child threads.

    - `type: "session.thread_status_idle"`

    - `id: string`

      Unique identifier for this event.

    - `agent_name: string`

      Name of the agent the thread runs.

    - `processed_at: string`

      Timestamp of the status transition.

      format: date-time

    - `session_thread_id: string`

      Public sthr_ ID of the thread that went idle.

    - `stop_details: BetaManagedAgentsSessionRefusalStopDetails or null`

      Structured information about why the thread stopped. `null` when there is nothing more to report.

    - `stop_reason: BetaManagedAgentsSessionEndTurn or BetaManagedAgentsSessionRequiresAction or BetaManagedAgentsSessionRetriesExhausted or 2 more`

      - `BetaManagedAgentsSessionEndTurn object`

        The agent completed its turn naturally and is ready for the next user message.

      - `BetaManagedAgentsSessionRequiresAction object`

        The agent is idle waiting on one or more blocking user-input events (tool confirmation, custom tool result, etc.). Resolving all of them transitions the session back to running. If the session has `async_tools` enabled, it can also go back to running after some of them are resolved, after an accepted `user.message`, or with no input from the client.

      - `BetaManagedAgentsSessionRetriesExhausted object`

        The turn ended because repeated errors exhausted the retry budget or an error escalated to `retry_status: 'exhausted'`.

      - `BetaManagedAgentsSessionBudgetReached object`

        The agent stopped because the session's tracked list cost reached its budget, or because its usage includes a model with no list price (which the budget cannot measure). Raise the budget to continue — or, if raising is rejected because a model has no list price, remove the budget.

      - `BetaManagedAgentsSessionRefusal object`

        The turn ended because the model's response was refused, for example by a safety classifier.

  - `BetaManagedAgentsSessionThreadStatusTerminatedEvent object`

    A session thread has terminated and will accept no further input. Emitted on the thread's own stream and cross-posted to the primary stream for child threads.

    - `type: "session.thread_status_terminated"`

    - `id: string`

      Unique identifier for this event.

    - `agent_name: string`

      Name of the agent the thread runs.

    - `processed_at: string`

      Timestamp of the status transition.

      format: date-time

    - `session_thread_id: string`

      Public sthr_ ID of the thread that terminated.

  - `BetaManagedAgentsSessionThreadStatusRescheduledEvent object`

    A session thread hit a transient error and is retrying automatically. Emitted on the thread's own stream and cross-posted to the primary stream for child threads.

    - `type: "session.thread_status_rescheduled"`

    - `id: string`

      Unique identifier for this event.

    - `agent_name: string`

      Name of the agent the thread runs.

    - `processed_at: string`

      Timestamp of the status transition.

      format: date-time

    - `session_thread_id: string`

      Public sthr_ ID of the thread that is retrying.

  - `BetaManagedAgentsBedrockSessionUpdatedEvent object`

    Emitted when a session update changed at least one field. The new configuration applies from the next turn.

    - `type: "session.updated"`

    - `id: string`

      Unique identifier for this event.

      pattern: ^sevt_(local_)?01[1-9A-HJ-NP-Za-km-z]{22}$

    - `processed_at: string`

      Timestamp when the update was applied.

      format: date-time

    - `sent_by: BetaManagedAgentsCallerIdentity or null`

      The caller that made the update. Null when none was recorded.

    - `agent: optional BetaManagedAgentsBedrockSessionAgent`

      The session's effective agent configuration after the update. Present only when the update changed `agent` (tools or mcp_servers); when present it is the full materialised snapshot, not a diff.

      - `type: "agent"`

      - `id: string`

        Unique identifier of the agent.

      - `description: string or null`

        Description of what the agent does. Null if unset.

      - `mcp_servers: array of BetaManagedAgentsGatewayMCPServer`

        MCP servers the agent connects to.

        - `BetaManagedAgentsAWSAgentCoreGatewayMCPServer object`

          MCP server connection through an Amazon Bedrock AgentCore gateway as returned in API responses.

          - `type: "aws_agentcore_gateway"`

          - `gateway_arn: string`

            ARN of the gateway.

          - `name: string`

            Unique name of this server, referenced by mcp_toolset configurations.

      - `model: BetaManagedAgentsModelConfig`

        Model the agent uses.

        - `id: BetaManagedAgentsModel`

          The model that will power your agent.

          See [models](https://docs.anthropic.com/en/docs/models-overview) for additional details and options.

          - `"claude-opus-5-6"`

            Powerful intelligence for coding, knowledge work, and long-running agents

          - `"claude-sonnet-5-6"`

            Efficient model for coding and agents

          - `"claude-fable-5-2"`

            Built for the most ambitious work in coding, enterprise workflows, and the sciences

          - `"claude-haiku-5-5"`

            Fastest model for high-volume, real-time tasks

          - `"claude-sonnet-5-5"`

            Efficient model for coding and agents

          - `"claude-opus-5-5"`

            Powerful intelligence for coding, knowledge work, and long-running agents

          - `"claude-fable-5-1"`

            Frontier intelligence for ambitious tasks across coding, scientific discovery, and enterprise workflows

          - `"claude-sonnet-5"`

            Efficient model for coding and agents

          - `"claude-fable-5"`

            Next generation of intelligence for the hardest knowledge work and coding problems

          - `"claude-opus-5"`

            Powerful intelligence for long-running agents and coding

          - `"claude-opus-4-8"`

            Powerful intelligence for long-running agents and coding

          - `"claude-opus-4-7"`

            Powerful intelligence for long-running agents and coding

          - `"claude-opus-4-6"`

            Powerful intelligence for long-running agents and coding

          - `"claude-sonnet-4-6"`

            Best combination of speed and intelligence

          - `"claude-haiku-4-5"`

          - `"claude-haiku-4-5-20251001"`

          - `"claude-opus-4-5"`

            **Deprecated**: Will reach end-of-life on January 22, 2027. Please migrate to claude-opus-5-5. Visit https://docs.anthropic.com/en/docs/resources/model-deprecations for more information.

            Powerful intelligence for long-running agents and coding

          - `"claude-opus-4-5-20251101"`

            **Deprecated**: Will reach end-of-life on January 22, 2027. Please migrate to claude-opus-5-5. Visit https://docs.anthropic.com/en/docs/resources/model-deprecations for more information.

            Powerful intelligence for long-running agents and coding

          - `string`

        - `effort: optional BetaManagedAgentsEffortLow or BetaManagedAgentsEffortMedium or BetaManagedAgentsEffortHigh or 2 more`

          How hard Claude works on each inference call. One of `low`, `medium`, `high`, `xhigh`, `max`. Always present; resolved to the per-model default at save time when not supplied.

          - `BetaManagedAgentsEffortLow object`

            Low effort. Favors latency over reasoning depth.

            - `type: "low"`

          - `BetaManagedAgentsEffortMedium object`

            Medium effort. Balances latency and reasoning depth.

            - `type: "medium"`

          - `BetaManagedAgentsEffortHigh object`

            High effort. Favors reasoning depth.

            - `type: "high"`

          - `BetaManagedAgentsEffortXHigh object`

            Extra-high effort. Not all models accept this level.

            - `type: "xhigh"`

          - `BetaManagedAgentsEffortMax object`

            Maximum effort. Favors reasoning depth over latency.

            - `type: "max"`

        - `inference_geo: optional string`

          Geographic region for model inference. When unset, requests fall through to the workspace's default_inference_geo.

        - `speed: optional "standard" or "fast"`

          Inference speed mode. `fast` provides significantly faster output token generation at premium pricing. Defaults to `standard`. Not all models support `fast`; invalid combinations are rejected at create time.

          - `"standard"`

          - `"fast"`

      - `multiagent: BetaManagedAgentsBedrockSessionMultiagent or null`

        Resolved multiagent orchestration configuration. Null when the agent is single-threaded.

        - `BetaManagedAgentsBedrockSessionMultiagentCoordinator object`

          Resolved coordinator topology with full agent definitions for each roster member.

          - `type: "coordinator"`

          - `agents: array of BetaManagedAgentsBedrockSessionRosterEntry`

            Full `agent` definitions the coordinator may spawn as session threads.

            - `BetaManagedAgentsBedrockSessionThreadAgent object`

              Resolved `agent` definition for a single `session_thread` on Amazon Bedrock. Snapshot of the agent at thread creation time. The multiagent roster is not repeated here; read it from the session's `agent`.

              - `type: "agent"`

              - `id: string`

                Unique identifier of the agent.

              - `description: string or null`

                Description of what the agent does. Null if unset.

              - `mcp_servers: array of BetaManagedAgentsGatewayMCPServer`

                MCP servers the agent connects to.

                - `BetaManagedAgentsAWSAgentCoreGatewayMCPServer object`

                  MCP server connection through an Amazon Bedrock AgentCore gateway as returned in API responses.

              - `model: BetaManagedAgentsModelConfig`

                Model the agent uses.

              - `name: string`

                Human-readable name of the agent.

              - `skills: array of BetaManagedAgentsSandboxSkill`

                Folders of skills available to the agent, with `{session_id}` filled in.

                - `BetaManagedAgentsSandboxPathSkill object`

                  A folder in the session's sandbox that contains skills, as returned in API responses.

                  - `type: "sandbox_path"`

                  - `path: string`

                    Absolute path of the folder.

                - `BetaManagedAgentsS3MountSkill object`

                  An S3 folder that contains skills, as returned in API responses.

                  - `type: "s3_mount"`

                  - `mount_path: string`

                    Where the folder is mounted in the sandbox.

                  - `region: string`

                    AWS Region of the bucket.

                  - `s3_uri: string`

                    The S3 folder, with exactly one trailing `/`. `{session_id}` is returned as written.

              - `system: string or null`

                System prompt. Null if unset.

              - `tools: array of BetaManagedAgentsBedrockAgentTool`

                Tool configurations available to the agent.

                - `BetaManagedAgentsAgentToolset20260401 object`

                  - `type: "agent_toolset_20260401"`

                  - `configs: array of BetaManagedAgentsAgentToolConfig`

                    - `BetaManagedAgentsBashToolConfig object`

                      Configuration for the bash tool.

                      - `type: "bash"`

                      - `enabled: boolean`

                      - `name: "bash"`

                      - `permission_policy: BetaManagedAgentsAlwaysAllowPolicy or BetaManagedAgentsAlwaysAskPolicy or BetaManagedAgentsAutoPolicy`

                        Permission policy for tool execution.

                        - `BetaManagedAgentsAlwaysAllowPolicy object`

                          Tool calls are automatically approved without user confirmation.

                          - `type: "always_allow"`

                        - `BetaManagedAgentsAlwaysAskPolicy object`

                          Tool calls require user confirmation before execution.

                          - `type: "always_ask"`

                        - `BetaManagedAgentsAutoPolicy object`

                          The server decides each tool call individually: it judges, from the tool, its input, and the session content so far, whether the call is safe to execute or high-risk, and evaluates it to allow when judged safe and to deny when judged high-risk. A call the server cannot reach a judgement on evaluates to ask, or for some causes to deny, for example when the organization is out of credits or has reached a spend limit.

                          - `type: "auto"`

                    - `BetaManagedAgentsEditToolConfig object`

                      Configuration for the edit tool.

                      - `type: "edit"`

                      - `enabled: boolean`

                      - `name: "edit"`

                      - `permission_policy: BetaManagedAgentsAlwaysAllowPolicy or BetaManagedAgentsAlwaysAskPolicy or BetaManagedAgentsAutoPolicy`

                        Permission policy for tool execution.

                        - `BetaManagedAgentsAlwaysAllowPolicy object`

                          Tool calls are automatically approved without user confirmation.

                        - `BetaManagedAgentsAlwaysAskPolicy object`

                          Tool calls require user confirmation before execution.

                        - `BetaManagedAgentsAutoPolicy object`

                          The server decides each tool call individually: it judges, from the tool, its input, and the session content so far, whether the call is safe to execute or high-risk, and evaluates it to allow when judged safe and to deny when judged high-risk. A call the server cannot reach a judgement on evaluates to ask, or for some causes to deny, for example when the organization is out of credits or has reached a spend limit.

                    - `BetaManagedAgentsReadToolConfig object`

                      Configuration for the read tool.

                      - `type: "read"`

                      - `enabled: boolean`

                      - `name: "read"`

                      - `permission_policy: BetaManagedAgentsAlwaysAllowPolicy or BetaManagedAgentsAlwaysAskPolicy or BetaManagedAgentsAutoPolicy`

                        Permission policy for tool execution.

                        - `BetaManagedAgentsAlwaysAllowPolicy object`

                          Tool calls are automatically approved without user confirmation.

                        - `BetaManagedAgentsAlwaysAskPolicy object`

                          Tool calls require user confirmation before execution.

                        - `BetaManagedAgentsAutoPolicy object`

                          The server decides each tool call individually: it judges, from the tool, its input, and the session content so far, whether the call is safe to execute or high-risk, and evaluates it to allow when judged safe and to deny when judged high-risk. A call the server cannot reach a judgement on evaluates to ask, or for some causes to deny, for example when the organization is out of credits or has reached a spend limit.

                    - `BetaManagedAgentsWriteToolConfig object`

                      Configuration for the write tool.

                      - `type: "write"`

                      - `enabled: boolean`

                      - `name: "write"`

                      - `permission_policy: BetaManagedAgentsAlwaysAllowPolicy or BetaManagedAgentsAlwaysAskPolicy or BetaManagedAgentsAutoPolicy`

                        Permission policy for tool execution.

                        - `BetaManagedAgentsAlwaysAllowPolicy object`

                          Tool calls are automatically approved without user confirmation.

                        - `BetaManagedAgentsAlwaysAskPolicy object`

                          Tool calls require user confirmation before execution.

                        - `BetaManagedAgentsAutoPolicy object`

                          The server decides each tool call individually: it judges, from the tool, its input, and the session content so far, whether the call is safe to execute or high-risk, and evaluates it to allow when judged safe and to deny when judged high-risk. A call the server cannot reach a judgement on evaluates to ask, or for some causes to deny, for example when the organization is out of credits or has reached a spend limit.

                    - `BetaManagedAgentsGlobToolConfig object`

                      Configuration for the glob tool.

                      - `type: "glob"`

                      - `enabled: boolean`

                      - `name: "glob"`

                      - `permission_policy: BetaManagedAgentsAlwaysAllowPolicy or BetaManagedAgentsAlwaysAskPolicy or BetaManagedAgentsAutoPolicy`

                        Permission policy for tool execution.

                        - `BetaManagedAgentsAlwaysAllowPolicy object`

                          Tool calls are automatically approved without user confirmation.

                        - `BetaManagedAgentsAlwaysAskPolicy object`

                          Tool calls require user confirmation before execution.

                        - `BetaManagedAgentsAutoPolicy object`

                          The server decides each tool call individually: it judges, from the tool, its input, and the session content so far, whether the call is safe to execute or high-risk, and evaluates it to allow when judged safe and to deny when judged high-risk. A call the server cannot reach a judgement on evaluates to ask, or for some causes to deny, for example when the organization is out of credits or has reached a spend limit.

                    - `BetaManagedAgentsGrepToolConfig object`

                      Configuration for the grep tool.

                      - `type: "grep"`

                      - `enabled: boolean`

                      - `name: "grep"`

                      - `permission_policy: BetaManagedAgentsAlwaysAllowPolicy or BetaManagedAgentsAlwaysAskPolicy or BetaManagedAgentsAutoPolicy`

                        Permission policy for tool execution.

                        - `BetaManagedAgentsAlwaysAllowPolicy object`

                          Tool calls are automatically approved without user confirmation.

                        - `BetaManagedAgentsAlwaysAskPolicy object`

                          Tool calls require user confirmation before execution.

                        - `BetaManagedAgentsAutoPolicy object`

                          The server decides each tool call individually: it judges, from the tool, its input, and the session content so far, whether the call is safe to execute or high-risk, and evaluates it to allow when judged safe and to deny when judged high-risk. A call the server cannot reach a judgement on evaluates to ask, or for some causes to deny, for example when the organization is out of credits or has reached a spend limit.

                    - `BetaManagedAgentsWebFetchToolConfig object`

                      Configuration for the web_fetch tool.

                      - `type: "web_fetch"`

                      - `enabled: boolean`

                      - `name: "web_fetch"`

                      - `permission_policy: BetaManagedAgentsAlwaysAllowPolicy or BetaManagedAgentsAlwaysAskPolicy or BetaManagedAgentsAutoPolicy`

                        Permission policy for tool execution.

                        - `BetaManagedAgentsAlwaysAllowPolicy object`

                          Tool calls are automatically approved without user confirmation.

                        - `BetaManagedAgentsAlwaysAskPolicy object`

                          Tool calls require user confirmation before execution.

                        - `BetaManagedAgentsAutoPolicy object`

                          The server decides each tool call individually: it judges, from the tool, its input, and the session content so far, whether the call is safe to execute or high-risk, and evaluates it to allow when judged safe and to deny when judged high-risk. A call the server cannot reach a judgement on evaluates to ask, or for some causes to deny, for example when the organization is out of credits or has reached a spend limit.

                      - `url_sources: BetaManagedAgentsWebFetchURLSources or null`

                        Which sources contribute URLs the tool may fetch, always in the object form. Null when not set, which allows every source.

                        - `client_tool_results: BetaManagedAgentsWebFetchURLSourceToolFilter or null`

                          Which custom tools' results contribute URLs that may be fetched. Null when not set, which allows every custom tool's results.

                          - `BetaManagedAgentsWebFetchURLSourceAll object`

                            Every URL from this source may be fetched. This is the default.

                            - `type: "all"`

                          - `BetaManagedAgentsWebFetchURLSourceNone object`

                            This source contributes no URLs that may be fetched.

                            - `type: "none"`

                          - `BetaManagedAgentsWebFetchURLSourceOnly object`

                            Only the named tools' results contribute URLs that may be fetched.

                            - `type: "only"`

                            - `tools: array of BetaManagedAgentsWebFetchURLSourceToolReference`

                              The tools whose results contribute. Between 1 and 128 entries, each with a different name. An empty list is rejected; use "none" to allow no tool's results.

                              - `type: "tool_reference"`

                                Must be "tool_reference".

                              - `name: string`

                                Name of the tool. Compared exactly, so upper and lower case letters are different.

                                minLength: 1, maxLength: 128

                          - `BetaManagedAgentsWebFetchURLSourceExcept object`

                            Every tool's results contribute URLs that may be fetched, except the named tools' results.

                            - `type: "except"`

                            - `tools: array of BetaManagedAgentsWebFetchURLSourceToolReference`

                              The tools whose results do not contribute. Between 1 and 128 entries, each with a different name. An empty list is rejected; use "all" to leave out no tool's results.

                              - `type: "tool_reference"`

                                Must be "tool_reference".

                              - `name: string`

                                Name of the tool. Compared exactly, so upper and lower case letters are different.

                                minLength: 1, maxLength: 128

                        - `server_tool_results: BetaManagedAgentsWebFetchURLSourceToolFilter or null`

                          Which of the web_search and web_fetch tools' results contribute URLs that may be fetched. Null when not set, which allows both.

                        - `user_input: BetaManagedAgentsWebFetchURLSourceUserInput or null`

                          Whether URLs in the text of user messages may be fetched. Null when not set, which allows them.

                          - `BetaManagedAgentsWebFetchURLSourceAll object`

                            Every URL from this source may be fetched. This is the default.

                          - `BetaManagedAgentsWebFetchURLSourceNone object`

                            This source contributes no URLs that may be fetched.

                      - `allowed_domains: optional array of string`

                      - `blocked_domains: optional array of string`

                      - `max_content_tokens: optional number or null`

                        format: int32

                    - `BetaManagedAgentsWebSearchToolConfig object`

                      Configuration for the web_search tool.

                      - `type: "web_search"`

                      - `enabled: boolean`

                      - `name: "web_search"`

                      - `permission_policy: BetaManagedAgentsAlwaysAllowPolicy or BetaManagedAgentsAlwaysAskPolicy or BetaManagedAgentsAutoPolicy`

                        Permission policy for tool execution.

                        - `BetaManagedAgentsAlwaysAllowPolicy object`

                          Tool calls are automatically approved without user confirmation.

                        - `BetaManagedAgentsAlwaysAskPolicy object`

                          Tool calls require user confirmation before execution.

                        - `BetaManagedAgentsAutoPolicy object`

                          The server decides each tool call individually: it judges, from the tool, its input, and the session content so far, whether the call is safe to execute or high-risk, and evaluates it to allow when judged safe and to deny when judged high-risk. A call the server cannot reach a judgement on evaluates to ask, or for some causes to deny, for example when the organization is out of credits or has reached a spend limit.

                      - `allowed_domains: optional array of string`

                      - `blocked_domains: optional array of string`

                      - `user_location: optional BetaManagedAgentsUserLocation or null`

                        Approximate user location for search result localization.

                        - `type: "approximate"`

                          Location precision. Only "approximate" is supported.

                        - `city: optional string or null`

                          City name.

                          minLength: 1, maxLength: 255

                        - `country: optional string or null`

                          Two-letter ISO 3166-1 country code, uppercase.

                          pattern: ^[A-Z]{2}$

                        - `region: optional string or null`

                          Region or state name.

                          minLength: 1, maxLength: 255

                        - `timezone: optional string or null`

                          IANA timezone identifier, e.g. "America/Los_Angeles".

                          minLength: 1, maxLength: 255

                  - `default_config: BetaManagedAgentsAgentToolsetDefaultConfig`

                    Resolved default configuration for agent tools.

                    - `enabled: boolean`

                    - `permission_policy: BetaManagedAgentsAlwaysAllowPolicy or BetaManagedAgentsAlwaysAskPolicy or BetaManagedAgentsAutoPolicy`

                      Permission policy for tool execution.

                      - `BetaManagedAgentsAlwaysAllowPolicy object`

                        Tool calls are automatically approved without user confirmation.

                      - `BetaManagedAgentsAlwaysAskPolicy object`

                        Tool calls require user confirmation before execution.

                      - `BetaManagedAgentsAutoPolicy object`

                        The server decides each tool call individually: it judges, from the tool, its input, and the session content so far, whether the call is safe to execute or high-risk, and evaluates it to allow when judged safe and to deny when judged high-risk. A call the server cannot reach a judgement on evaluates to ask, or for some causes to deny, for example when the organization is out of credits or has reached a spend limit.

                - `BetaManagedAgentsMCPToolset object`

                  - `type: "mcp_toolset"`

                  - `configs: array of BetaManagedAgentsMCPToolConfig`

                    - `enabled: boolean`

                    - `name: string`

                    - `permission_policy: BetaManagedAgentsAlwaysAllowPolicy or BetaManagedAgentsAlwaysAskPolicy or BetaManagedAgentsAutoPolicy`

                      Permission policy for tool execution.

                      - `BetaManagedAgentsAlwaysAllowPolicy object`

                        Tool calls are automatically approved without user confirmation.

                      - `BetaManagedAgentsAlwaysAskPolicy object`

                        Tool calls require user confirmation before execution.

                      - `BetaManagedAgentsAutoPolicy object`

                        The server decides each tool call individually: it judges, from the tool, its input, and the session content so far, whether the call is safe to execute or high-risk, and evaluates it to allow when judged safe and to deny when judged high-risk. A call the server cannot reach a judgement on evaluates to ask, or for some causes to deny, for example when the organization is out of credits or has reached a spend limit.

                  - `default_config: BetaManagedAgentsMCPToolsetDefaultConfig`

                    Resolved default configuration for all tools from an MCP server.

                    - `enabled: boolean`

                    - `permission_policy: BetaManagedAgentsAlwaysAllowPolicy or BetaManagedAgentsAlwaysAskPolicy or BetaManagedAgentsAutoPolicy`

                      Permission policy for tool execution.

                      - `BetaManagedAgentsAlwaysAllowPolicy object`

                        Tool calls are automatically approved without user confirmation.

                      - `BetaManagedAgentsAlwaysAskPolicy object`

                        Tool calls require user confirmation before execution.

                      - `BetaManagedAgentsAutoPolicy object`

                        The server decides each tool call individually: it judges, from the tool, its input, and the session content so far, whether the call is safe to execute or high-risk, and evaluates it to allow when judged safe and to deny when judged high-risk. A call the server cannot reach a judgement on evaluates to ask, or for some causes to deny, for example when the organization is out of credits or has reached a spend limit.

                  - `mcp_server_name: string`

                - `BetaManagedAgentsCustomTool object`

                  A custom tool as returned in API responses.

                  - `type: "custom"`

                  - `description: string`

                  - `input_schema: BetaManagedAgentsCustomToolInputSchema`

                    JSON Schema for custom tool input parameters.

                    - `type: "object"`

                    - `properties: optional map[unknown] or null`

                    - `required: optional array of string or null`

                  - `name: string`

                  - `permission_policy: optional BetaManagedAgentsAlwaysAllowPolicy or BetaManagedAgentsAlwaysAskPolicy or BetaManagedAgentsAutoPolicy`

                    Permission policy for this tool. Can be absent when none was set, which means always_allow.

                    - `BetaManagedAgentsAlwaysAllowPolicy object`

                      Tool calls are automatically approved without user confirmation.

                    - `BetaManagedAgentsAlwaysAskPolicy object`

                      Tool calls require user confirmation before execution.

                    - `BetaManagedAgentsAutoPolicy object`

                      The server decides each tool call individually: it judges, from the tool, its input, and the session content so far, whether the call is safe to execute or high-risk, and evaluates it to allow when judged safe and to deny when judged high-risk. A call the server cannot reach a judgement on evaluates to ask, or for some causes to deny, for example when the organization is out of credits or has reached a spend limit.

                - `BetaManagedAgentsMemoryToolset20261030 object`

                  The memory toolset of an agent, with every default filled in.

                  - `type: "memory_toolset_20261030"`

                  - `configs: array of BetaManagedAgentsMemoryToolConfig`

                    The entries the request sent, in its order. Empty if it sent none.

                    - `type: BetaManagedAgentsMemoryToolName`

                      The same value as `name`.

                      - `"memory_list"`

                      - `"memory_read"`

                      - `"memory_search"`

                      - `"memory_write"`

                      - `"memory_str_replace"`

                      - `"memory_append"`

                      - `"memory_delete"`

                    - `enabled: boolean`

                    - `name: BetaManagedAgentsMemoryToolName`

                      Memory tool identifier. `memory_list`, `memory_read` and `memory_search` read. `memory_write`, `memory_str_replace`, `memory_append` and `memory_delete` write.

                    - `permission_policy: BetaManagedAgentsAlwaysAllowPolicy or BetaManagedAgentsAlwaysAskPolicy or BetaManagedAgentsAutoPolicy`

                      Permission policy for tool execution.

                      - `BetaManagedAgentsAlwaysAllowPolicy object`

                        Tool calls are automatically approved without user confirmation.

                      - `BetaManagedAgentsAlwaysAskPolicy object`

                        Tool calls require user confirmation before execution.

                      - `BetaManagedAgentsAutoPolicy object`

                        The server decides each tool call individually: it judges, from the tool, its input, and the session content so far, whether the call is safe to execute or high-risk, and evaluates it to allow when judged safe and to deny when judged high-risk. A call the server cannot reach a judgement on evaluates to ask, or for some causes to deny, for example when the organization is out of credits or has reached a spend limit.

                  - `default_config: BetaManagedAgentsAgentToolsetDefaultConfig`

                    Resolved default configuration for agent tools.

              - `version: number`

                Version of the agent the snapshot was taken from.

                format: int32

      - `name: string`

        Human-readable name of the agent.

      - `skills: array of BetaManagedAgentsSandboxSkill`

        Folders of skills available to the agent, with `{session_id}` filled in.

        - `BetaManagedAgentsSandboxPathSkill object`

          A folder in the session's sandbox that contains skills, as returned in API responses.

        - `BetaManagedAgentsS3MountSkill object`

          An S3 folder that contains skills, as returned in API responses.

      - `system: string or null`

        System prompt. Null if unset.

      - `tools: array of BetaManagedAgentsBedrockAgentTool`

        Tool configurations available to the agent.

        - `BetaManagedAgentsAgentToolset20260401 object`

        - `BetaManagedAgentsMCPToolset object`

        - `BetaManagedAgentsCustomTool object`

          A custom tool as returned in API responses.

        - `BetaManagedAgentsMemoryToolset20261030 object`

          The memory toolset of an agent, with every default filled in.

      - `version: number`

        Version of the agent the session was created from.

        format: int32

    - `budget: optional BetaManagedAgentsBudgetLimit or null`

      The session's budget after the update: the new budget when set or replaced, or null when the update removed it. Present only when the update changed the budget.

      - `type: "limit"`

      - `max_list_cost: BetaMonetaryAmount`

        Maximum list cost the session may accrue. List price is used regardless of any negotiated discount, so the cap fires at or before the actual charge.

        - `amount: string`

          Amount in minor units of the currency, as an integer decimal string with no leading zeros: "2500" is $25.00 and "50" is fifty cents. A string rather than a number so no float rounding is ever applied.

          maxLength: 19, pattern: ^(0|[1-9]\d*)$

        - `currency: BetaCurrency`

          Uppercase ISO-4217 currency code. `USD` is the only currency currently supported; the accepted set is closed and grows only when a new currency is priced.

    - `metadata: optional map[string]`

      The session's full metadata after the update, when this field has entries. If the field is absent or `{}`, the metadata did not change or was cleared. To get the metadata, read the session.

    - `title: optional string`

      The session's new title. Present only when the update changed it.

  - `BetaManagedAgentsSessionDeletedEvent object`

    Emitted when a session has been deleted. Terminates any active event stream — no further events will be emitted for this session.

    - `type: "session.deleted"`

    - `id: string`

      Unique identifier for this event.

    - `processed_at: string`

      Timestamp when the session was deleted.

      format: date-time

  - `BetaManagedAgentsSessionUsageEvent object`

    Periodic snapshot of the session's cumulative usage and tracked list cost.

    - `type: "session.usage"`

    - `id: string`

      Unique identifier for this event.

    - `processed_at: string`

      Timestamp when the snapshot was taken.

      format: date-time

    - `usage: BetaManagedAgentsSessionUsageSnapshot`

      The session's cumulative usage at the snapshot time.

      - `active_seconds: optional number`

        Cumulative time in seconds during which the session had at least one thread in running status. Overlapping activity from concurrent threads is counted once. This is the duration the session's runtime cost is priced on.

        format: double

      - `cache_creation: optional BetaManagedAgentsCacheCreationUsage`

        Tokens used to create prompt cache entries, broken down by cache TTL.

        - `ephemeral_1h_input_tokens: optional number`

          Tokens used to create 1-hour ephemeral cache entries.

          format: int64

        - `ephemeral_5m_input_tokens: optional number`

          Tokens used to create 5-minute ephemeral cache entries.

          format: int64

      - `cache_read_input_tokens: optional number`

        Total tokens read from prompt cache.

        format: int64

      - `input_tokens: optional number`

        Total input tokens consumed across all turns.

        format: int64

      - `list_cost: optional BetaMonetaryAmount`

        Cumulative list cost of the session across all turns, priced at public list rates.

      - `output_tokens: optional number`

        Total output tokens generated across all turns.

        format: int64

      - `server_tool_use: optional BetaManagedAgentsServerToolUsage`

        Cumulative server-executed tool usage across all turns.

        - `web_fetch_requests: optional number`

          Number of server-executed web fetch requests.

          format: int32

        - `web_search_requests: optional number`

          Number of server-executed web search requests.

          format: int32

    - `budget: optional BetaManagedAgentsBudgetLimit or null`

      The session's configured budget at the snapshot time, or null when the session has no budget.

  - `BetaManagedAgentsBedrockAgentMCPElicitationEvent object`

    An MCP server needs a person to act before it can finish a tool call, for example to sign in or give consent at a link. MCP calls this an elicitation. The person is the one who signed in through an identity provider and created the session: the `person_actor` in the session's `created_by`. The service sends this event only on a session that a person created and whose agent names a gateway that takes the person's token. On any other session, for example one whose `created_by` is a `role_actor`, a tool call whose MCP server asks ends with an error result.

    Show the request to the person, then send a `user.mcp_elicitation_response` event. Until then, or until a `user.interrupt` reaches the thread, the call waits. Such an interrupt ends the tool call with an error result, and the service applies no answer after it. The wait has no default answer and no time limit, but you can answer only while the session accepts events: a terminated or archived session accepts none. If the person needs a new link, send `accept`. A new link comes only if the MCP server asks again.

    Act on this event when it arrives. Do not wait for `session.status_idle`, which comes only when every thread is idle. The `session.thread_status_idle` event of the waiting thread has `stop_reason.type` `requires_action`, and its `stop_reason.event_ids` holds this event's id.

    - `type: "agent.mcp_elicitation"`

    - `id: string`

      Identifier for this event. A child thread's event has two copies, one in each stream, with the same id. A `user.mcp_elicitation_response` names it in `mcp_elicitation_id`.

      pattern: ^sevt_(local_)?01[1-9A-HJ-NP-Za-km-z]{22}$

    - `mcp_server_name: string`

      Name of the MCP server that asks. It is the same name as on the `agent.mcp_tool_use` event of the waiting call, and it names an entry of `mcp_servers` on the agent whose thread made the call.

    - `mcp_tool_use_id: string`

      The id of the `agent.mcp_tool_use` event of the waiting call. That event has the tool's name. If a child thread made the call, that event may be in the child thread's stream and not in the primary thread's stream. On the primary thread's copy of this event, `session_thread_id` names that thread.

      pattern: ^sevt_(local_)?01[1-9A-HJ-NP-Za-km-z]{22}$

    - `processed_at: string`

      Timestamp when this event was processed.

      format: date-time

    - `request: BetaManagedAgentsBedrockMCPElicitationRequest`

      What the MCP server asks the person to do.

      - `BetaManagedAgentsBedrockMCPElicitationURLRequest object`

        A link that the MCP server asks the person to open. The MCP server writes both the link and the message, and the service checks the form of the link and its host, not the page that it leads to. Every AWS account shares that host, so the host does not show who made the link or where it leads. Treat the link and the message as untrusted content from the MCP server. Show the person the whole link and which MCP server asks (`mcp_server_name` on the `agent.mcp_elicitation` event). Do not fetch or open the link until the person chooses to. Open it in a browser view that neither your application nor a model can read.

        - `type: "url"`

        - `message: string`

          Plain text from the MCP server, at most 10,000 characters. Empty when the MCP server gave none. The service takes the link out of this text: a word that holds the link's host reads `[link removed]`, and the whole text reads `[link removed]` when another word holds a part of the link that can be secret. Show it as plain text. Do not turn any address in it into a clickable link.

        - `url: string or null`

          The link, an `https` address of at most 8,192 bytes on the host `bedrock-agentcore.{region}.amazonaws.com`, where `{region}` is the AWS Region in the gateway's `gateway_arn`, with no port, user name or password. Only the person who created the session can read it. Every other caller gets null: to get the link, your application must read this event while signed in as that person.

    - `session_thread_id: string or null`

      The id of the child thread that made the call. It has a value only on the copy of this event in the primary thread's stream. Null on the child thread's own stream, and when the primary thread made the call. Both copies have the same `id`, so answer once.

      pattern: ^sthr_(local_)?01[1-9A-HJ-NP-Za-km-z]{22}$

  - `BetaManagedAgentsBedrockUserMCPElicitationResponseEvent object`

    An answer to an `agent.mcp_elicitation`, as the service returns it. The event list holds only the answer that the service applied. The response to your send-events request holds this event for every answer, even for an answer that the service did not apply.

    - `type: "user.mcp_elicitation_response"`

    - `id: string`

      Unique identifier for this event.

      pattern: ^sevt_(local_)?01[1-9A-HJ-NP-Za-km-z]{22}$

    - `mcp_elicitation_id: string`

      The id of the `agent.mcp_elicitation` event that this answers.

      pattern: ^sevt_(local_)?01[1-9A-HJ-NP-Za-km-z]{22}$

    - `processed_at: string or null`

      Timestamp when the service applied the answer. Null until then, so it is always null in the response to your send-events request.

      format: date-time

    - `response: BetaManagedAgentsBedrockMCPElicitationResponse`

      The answer. More types can be added: if you read a type that you do not recognize, treat the elicitation as answered.

      - `BetaManagedAgentsBedrockMCPElicitationAccept object`

        Send this in any of three cases: your application has completed the consent (see the parameters of `user.mcp_elicitation_response`), the person has already given the same consent at a different link, or the person needs a new link. The service then makes the tool call again with the same input, and writes no second `agent.mcp_tool_use` event. If the tool is by then removed or disabled, or the `mcp_servers` entry of that name has changed, the service does not make the call, and the tool call ends with an error result. If the first call already changed something, that change can happen twice. `accept` does not show that the consent succeeded: only the MCP server knows that, and it can ask again with a new `agent.mcp_elicitation`.

        - `type: "accept"`

      - `BetaManagedAgentsBedrockMCPElicitationDecline object`

        The person said no. The tool call ends with an error result.

        - `type: "decline"`

      - `BetaManagedAgentsBedrockMCPElicitationCancel object`

        The person left without choosing. The tool call ends with an error result.

        - `type: "cancel"`

    - `sent_by: BetaManagedAgentsCallerIdentity or null`

      The caller that sent this event. Null when no sender was recorded.

    - `session_thread_id: string or null`

      The id of the child thread that waited. Null if the primary thread made the call. It can also be null in the response to your send-events request, for an answer that the service did not apply. This event is in the primary thread's stream.

      pattern: ^sthr_(local_)?01[1-9A-HJ-NP-Za-km-z]{22}$

  - `BetaManagedAgentsSpanModelRequestStartEvent object`

    Emitted when a model request is initiated by the agent.

    - `type: "span.model_request_start"`

    - `id: string`

      Unique identifier for this event.

    - `processed_at: string`

      Timestamp when the model request started.

      format: date-time

  - `BetaManagedAgentsSpanModelRequestEndEvent object`

    Emitted when a model request completes.

    - `type: "span.model_request_end"`

    - `id: string`

      Unique identifier for this event.

    - `is_error: boolean or null`

      Whether the model request resulted in an error.

    - `model_request_start_id: string`

      The id of the corresponding `span.model_request_start` event.

    - `model_usage: BetaManagedAgentsSpanModelUsage`

      Token usage for this model request.

      - `cache_creation_input_tokens: number`

        Tokens used to create prompt cache in this request.

        format: int32

      - `cache_read_input_tokens: number`

        Tokens read from prompt cache in this request.

        format: int32

      - `input_tokens: number`

        Input tokens consumed by this request.

        format: int32

      - `output_tokens: number`

        Output tokens generated by this request.

        format: int32

      - `speed: optional "standard" or "fast" or null`

        Inference speed tier this request actually ran at. Mirrors `usage.speed` on /v1/messages. Only present when the fast-mode beta is active.

        - `"standard"`

        - `"fast"`

    - `processed_at: string`

      Timestamp when the model request completed.

      format: date-time

  - `BetaManagedAgentsSpanOutcomeEvaluationStartEvent object`

    Emitted when an outcome evaluation cycle begins.

    - `type: "span.outcome_evaluation_start"`

    - `id: string`

      Unique identifier for this event.

    - `iteration: number`

      0-indexed revision cycle. 0 is the first evaluation; 1 is the re-evaluation after the first revision; etc.

      format: int32

    - `outcome_id: string`

      The `outc_` ID of the outcome being evaluated.

    - `processed_at: string`

      Timestamp when outcome evaluation started.

      format: date-time

  - `BetaManagedAgentsSpanOutcomeEvaluationOngoingEvent object`

    Periodic heartbeat emitted while an outcome evaluation cycle is in progress. Distinguishes 'evaluation is actively running' from 'evaluation is stuck' between the corresponding `span.outcome_evaluation_start` and `span.outcome_evaluation_end` events.

    - `type: "span.outcome_evaluation_ongoing"`

    - `id: string`

      Unique identifier for this event.

    - `iteration: number`

      0-indexed revision cycle, matching the corresponding `span.outcome_evaluation_start`.

      format: int32

    - `outcome_id: string`

      The `outc_` ID of the outcome being evaluated.

    - `processed_at: string`

      Timestamp when this heartbeat was emitted.

      format: date-time

  - `BetaManagedAgentsSpanOutcomeEvaluationEndEvent object`

    Emitted when an outcome evaluation cycle completes. Carries the verdict and aggregate token usage. A verdict of `needs_revision` means another evaluation cycle follows; `satisfied`, `max_iterations_reached`, `failed`, or `interrupted` are terminal — no further evaluation cycles follow.

    - `type: "span.outcome_evaluation_end"`

    - `id: string`

      Unique identifier for this event.

    - `explanation: string`

      Human-readable explanation of the verdict. For `needs_revision`, describes which criteria failed and why.

    - `iteration: number`

      0-indexed revision cycle, matching the corresponding `span.outcome_evaluation_start`.

      format: int32

    - `outcome_evaluation_start_id: string`

      The id of the corresponding `span.outcome_evaluation_start` event.

    - `outcome_id: string`

      The `outc_` ID of the outcome being evaluated.

    - `processed_at: string`

      Timestamp when outcome evaluation ended.

      format: date-time

    - `result: string`

      Evaluation verdict. 'satisfied': criteria met, session goes idle. 'needs_revision': criteria not met, another revision cycle follows. 'max_iterations_reached': evaluation budget exhausted with criteria still unmet — one final acknowledgment turn follows before the session goes idle, but no further evaluation runs. 'failed': grader determined the rubric does not apply to the deliverables. 'interrupted': user sent an interrupt while evaluation was in progress.

    - `usage: BetaManagedAgentsSpanModelUsage`

      Aggregate token usage for this evaluation cycle. Sums across all grader model requests within the cycle.

  - `BetaManagedAgentsStartEvent object`

    Opens a preview of a buffered event. Carries the previewed event's type and id only. Followed by zero or more event_delta events with the same event id, normally concluded by the buffered event carrying that id. If the producing model request ends without that event (an error or interrupt mid-stream), its terminal span.model_request_end closes the preview. Only sent on stream connections that opt in via event_deltas; never appears in event history.

    - `type: "event_start"`

    - `event: BetaManagedAgentsStartEventPreview`

      The previewed event's type and id. The event type determines which delta types the preview's event_delta events carry: agent.message events stream content_delta fragments; agent.thinking previews are start-only — no deltas follow, and the buffered agent.thinking with the same id concludes them.

      - `BetaManagedAgentsAgentMessagePreview object`

        - `type: "agent.message"`

        - `id: string`

          The id the buffered agent.message will carry if it is emitted. Matches the event_id on this preview's event_delta events.

      - `BetaManagedAgentsAgentThinkingPreview object`

        - `type: "agent.thinking"`

        - `id: string`

          The id the buffered agent.thinking will carry if it is emitted. Start-only — no event_delta events follow.

  - `BetaManagedAgentsDeltaEvent object`

    An incremental update to an event that is still being streamed. Deltas are best-effort and may stop early; when the buffered event with id == event_id is produced it carries the complete content. A model request that ends early (an error or interrupt) produces no buffered event — its terminal span.model_request_end closes the preview. Only sent on stream connections that opt in via event_deltas; never appears in event history.

    - `type: "event_delta"`

    - `delta: BetaManagedAgentsDeltaContent`

      One fragment of the previewed event. The delta type is named for the previewed event's field it streams into: agent.message events stream content_delta fragments, each a partial element of the content array.

      - `type: "content_delta"`

      - `content: BetaManagedAgentsTextBlock`

        A partial element of the content array at index, typed like the element itself — the same shape the buffered agent.message carries in content.

      - `index: optional number`

        Which entry in the previewed event's content array this fragment lands in. Insert content as that entry when the index is new; append to the existing entry otherwise.

    - `event_id: string`

      The id of the event being previewed. Matches event.id on the corresponding event_start and the buffered event that reconciles the preview.

#### Example

```bash
curl https://bedrock.$AWS_REGION.amazonaws.com/anthropic/v1/sessions/$SESSION_ID/events/stream \
    -H 'anthropic-version: 2026-10-21' \
    -H 'anthropic-beta: managed-agents-2026-04-01' \
    --aws-sigv4 "aws:amz:$AWS_REGION:bedrock" \
    --user "$AWS_ACCESS_KEY_ID:$AWS_SECRET_ACCESS_KEY" \
    -H "x-amz-security-token: $AWS_SESSION_TOKEN"
```

##### Response (200)

```json
{
  "id": "sevt_011CZkZGPp1iBcp4kaQSihUm",
  "content": [
    {
      "text": "Summarize claim 2291.",
      "type": "text"
    }
  ],
  "sent_by": {
    "arn": "arn:aws:iam::111122223333:role/ExampleRole",
    "role_id": "AROAEXAMPLEID",
    "type": "role_actor"
  },
  "type": "user.message",
  "processed_at": "2026-03-15T10:00:00Z"
}
```

## Bedrock › Sessions › Threads

### List Session Threads

**GET** `/anthropic/v1/sessions/{session_id}/threads`

List Session Threads

#### Path parameters

- `session_id: string`

  Session ID to list threads for.

#### Query parameters

- `limit: optional number`

  Maximum results per page, from 1 to 1000. The default is not fixed, so send this field if you need a known page size.

  format: int32, maximum: 1000

- `page: optional string`

  Opaque pagination cursor from a previous response's `next_page`. Forward-only.

#### Headers

- `"anthropic-version": optional string`

  The version of the Claude API you want to use.

  Read more about versioning and our version history [here](https://platform.claude.com/docs/en/api/versioning?sdk=http).

- `"anthropic-beta": optional array of AnthropicBeta`

  This endpoint is in beta: requests must send `managed-agents-2026-04-01` in this header.

  - `string`

  - `"computer-use-2024-10-22"`

  - `"computer-use-2025-01-24"`

  - `"output-128k-2025-02-19"`

  - `"mcp-client-2025-04-04"`

  - `"mcp-client-2025-11-20"`

  - `"dev-full-thinking-2025-05-14"`

  - `"interleaved-thinking-2025-05-14"`

  - `"code-execution-2025-05-22"`

  - `"context-1m-2025-08-07"`

  - `"context-management-2025-06-27"`

  - `"model-context-window-exceeded-2025-08-26"`

  - `"fast-mode-2026-02-01"`

  - `"output-300k-2026-03-24"`

  - `"user-profiles-2026-03-24"`

  - `"user-profiles-2026-08-18"`

  - `"user-profiles-2026-09-04"`

  - `"advisor-tool-2026-03-01"`

  - `"managed-agents-2026-04-01"`

  - `"dreaming-2026-04-21"`

  - `"thinking-token-count-2026-05-13"`

  - `"server-side-fallback-2026-06-01"`

  - `"server-side-fallback-2026-07-01"`

  - `"fallback-credit-2026-06-01"`

  - `"fallback-credit-2026-07-01"`

  - `"agent-memory-2026-07-22"`

  - `"mid-conversation-tool-changes-2026-07-01"`

  - `"compact-2026-01-12"`

  - `"computer-use-2025-11-24"`

  - `"mcp-tunnels-2026-06-22"`

  - `"structured-outputs-2025-11-13"`

  - `"task-budgets-2026-03-13"`

  - `"thinking-display-updates-2026-08-18"`

  - `"mid-conversation-output-config-2026-07-01"`

  - `"thinking-binding-controls-2026-08-01"`

  - `"mid-conversation-system-clear-at-2026-08-21"`

  - `"compact-2026-09-04"`

  - `"inline-tools-2026-09-15"`

  - `"mcp-client-2026-09-15"`

  - `"ce-plugins-2026-09-01"`

  - `"spend-limit-reads-2026-09-26"`

  - `"telemetry-destinations-2026-08-11"`

  - `"webhooks-2026-10-07"`

  - `"admin-user-sign-out-2026-10-08"`

  - `"message-threads-2026-08-12"`

  - `"analytics-usage-cost-2026-08-24"`

  - `"experimental-claude-tag-2026-10-21"`

  - `"admin-ip-allowlist-2026-10-22"`

  - `"ce-claude-code-managed-settings-2026-10-06"`

  - `"ce-connectors-2026-09-16"`

  - `"ce-project-tags-2026-10-09"`

  - `"efs-2026-10-01"`

  - `"google-managed-data-controls-2026-09-01"`

  - `"mcp-client-2026-11-21"`

  - `"platform-efs-attestation-2026-11-05"`

  - `"resumption-2026-10-08"`

  - `"thinking-display-titles-2026-12-01"`

  - `"user-profiles-billing-2026-10-01"`

#### Returns

- `data: array of BetaManagedAgentsBedrockSessionThread`

  Threads in the session, primary first then children in spawn order.

  - `type: "session_thread"`

  - `id: string`

    Unique identifier for this thread.

    pattern: ^sthr_(local_)?01[1-9A-HJ-NP-Za-km-z]{22}$

  - `agent: BetaManagedAgentsBedrockSessionThreadAgentEntry`

    Resolved agent definition for this thread. Snapshot of the agent at thread creation time.

    - `BetaManagedAgentsBedrockSessionThreadAgent object`

      Resolved `agent` definition for a single `session_thread` on Amazon Bedrock. Snapshot of the agent at thread creation time. The multiagent roster is not repeated here; read it from the session's `agent`.

      - `type: "agent"`

      - `id: string`

        Unique identifier of the agent.

      - `description: string or null`

        Description of what the agent does. Null if unset.

      - `mcp_servers: array of BetaManagedAgentsGatewayMCPServer`

        MCP servers the agent connects to.

        - `BetaManagedAgentsAWSAgentCoreGatewayMCPServer object`

          MCP server connection through an Amazon Bedrock AgentCore gateway as returned in API responses.

          - `type: "aws_agentcore_gateway"`

          - `gateway_arn: string`

            ARN of the gateway.

          - `name: string`

            Unique name of this server, referenced by mcp_toolset configurations.

      - `model: BetaManagedAgentsModelConfig`

        Model the agent uses.

        - `id: BetaManagedAgentsModel`

          The model that will power your agent.

          See [models](https://docs.anthropic.com/en/docs/models-overview) for additional details and options.

          - `"claude-opus-5-6"`

            Powerful intelligence for coding, knowledge work, and long-running agents

          - `"claude-sonnet-5-6"`

            Efficient model for coding and agents

          - `"claude-fable-5-2"`

            Built for the most ambitious work in coding, enterprise workflows, and the sciences

          - `"claude-haiku-5-5"`

            Fastest model for high-volume, real-time tasks

          - `"claude-sonnet-5-5"`

            Efficient model for coding and agents

          - `"claude-opus-5-5"`

            Powerful intelligence for coding, knowledge work, and long-running agents

          - `"claude-fable-5-1"`

            Frontier intelligence for ambitious tasks across coding, scientific discovery, and enterprise workflows

          - `"claude-sonnet-5"`

            Efficient model for coding and agents

          - `"claude-fable-5"`

            Next generation of intelligence for the hardest knowledge work and coding problems

          - `"claude-opus-5"`

            Powerful intelligence for long-running agents and coding

          - `"claude-opus-4-8"`

            Powerful intelligence for long-running agents and coding

          - `"claude-opus-4-7"`

            Powerful intelligence for long-running agents and coding

          - `"claude-opus-4-6"`

            Powerful intelligence for long-running agents and coding

          - `"claude-sonnet-4-6"`

            Best combination of speed and intelligence

          - `"claude-haiku-4-5"`

          - `"claude-haiku-4-5-20251001"`

          - `"claude-opus-4-5"`

            **Deprecated**: Will reach end-of-life on January 22, 2027. Please migrate to claude-opus-5-5. Visit https://docs.anthropic.com/en/docs/resources/model-deprecations for more information.

            Powerful intelligence for long-running agents and coding

          - `"claude-opus-4-5-20251101"`

            **Deprecated**: Will reach end-of-life on January 22, 2027. Please migrate to claude-opus-5-5. Visit https://docs.anthropic.com/en/docs/resources/model-deprecations for more information.

            Powerful intelligence for long-running agents and coding

          - `string`

        - `effort: optional BetaManagedAgentsEffortLow or BetaManagedAgentsEffortMedium or BetaManagedAgentsEffortHigh or 2 more`

          How hard Claude works on each inference call. One of `low`, `medium`, `high`, `xhigh`, `max`. Always present; resolved to the per-model default at save time when not supplied.

          - `BetaManagedAgentsEffortLow object`

            Low effort. Favors latency over reasoning depth.

            - `type: "low"`

          - `BetaManagedAgentsEffortMedium object`

            Medium effort. Balances latency and reasoning depth.

            - `type: "medium"`

          - `BetaManagedAgentsEffortHigh object`

            High effort. Favors reasoning depth.

            - `type: "high"`

          - `BetaManagedAgentsEffortXHigh object`

            Extra-high effort. Not all models accept this level.

            - `type: "xhigh"`

          - `BetaManagedAgentsEffortMax object`

            Maximum effort. Favors reasoning depth over latency.

            - `type: "max"`

        - `inference_geo: optional string`

          Geographic region for model inference. When unset, requests fall through to the workspace's default_inference_geo.

        - `speed: optional "standard" or "fast"`

          Inference speed mode. `fast` provides significantly faster output token generation at premium pricing. Defaults to `standard`. Not all models support `fast`; invalid combinations are rejected at create time.

          - `"standard"`

          - `"fast"`

      - `name: string`

        Human-readable name of the agent.

      - `skills: array of BetaManagedAgentsSandboxSkill`

        Folders of skills available to the agent, with `{session_id}` filled in.

        - `BetaManagedAgentsSandboxPathSkill object`

          A folder in the session's sandbox that contains skills, as returned in API responses.

          - `type: "sandbox_path"`

          - `path: string`

            Absolute path of the folder.

        - `BetaManagedAgentsS3MountSkill object`

          An S3 folder that contains skills, as returned in API responses.

          - `type: "s3_mount"`

          - `mount_path: string`

            Where the folder is mounted in the sandbox.

          - `region: string`

            AWS Region of the bucket.

          - `s3_uri: string`

            The S3 folder, with exactly one trailing `/`. `{session_id}` is returned as written.

      - `system: string or null`

        System prompt. Null if unset.

      - `tools: array of BetaManagedAgentsBedrockAgentTool`

        Tool configurations available to the agent.

        - `BetaManagedAgentsAgentToolset20260401 object`

          - `type: "agent_toolset_20260401"`

          - `configs: array of BetaManagedAgentsAgentToolConfig`

            - `BetaManagedAgentsBashToolConfig object`

              Configuration for the bash tool.

              - `type: "bash"`

              - `enabled: boolean`

              - `name: "bash"`

              - `permission_policy: BetaManagedAgentsAlwaysAllowPolicy or BetaManagedAgentsAlwaysAskPolicy or BetaManagedAgentsAutoPolicy`

                Permission policy for tool execution.

                - `BetaManagedAgentsAlwaysAllowPolicy object`

                  Tool calls are automatically approved without user confirmation.

                  - `type: "always_allow"`

                - `BetaManagedAgentsAlwaysAskPolicy object`

                  Tool calls require user confirmation before execution.

                  - `type: "always_ask"`

                - `BetaManagedAgentsAutoPolicy object`

                  The server decides each tool call individually: it judges, from the tool, its input, and the session content so far, whether the call is safe to execute or high-risk, and evaluates it to allow when judged safe and to deny when judged high-risk. A call the server cannot reach a judgement on evaluates to ask, or for some causes to deny, for example when the organization is out of credits or has reached a spend limit.

                  - `type: "auto"`

            - `BetaManagedAgentsEditToolConfig object`

              Configuration for the edit tool.

              - `type: "edit"`

              - `enabled: boolean`

              - `name: "edit"`

              - `permission_policy: BetaManagedAgentsAlwaysAllowPolicy or BetaManagedAgentsAlwaysAskPolicy or BetaManagedAgentsAutoPolicy`

                Permission policy for tool execution.

                - `BetaManagedAgentsAlwaysAllowPolicy object`

                  Tool calls are automatically approved without user confirmation.

                - `BetaManagedAgentsAlwaysAskPolicy object`

                  Tool calls require user confirmation before execution.

                - `BetaManagedAgentsAutoPolicy object`

                  The server decides each tool call individually: it judges, from the tool, its input, and the session content so far, whether the call is safe to execute or high-risk, and evaluates it to allow when judged safe and to deny when judged high-risk. A call the server cannot reach a judgement on evaluates to ask, or for some causes to deny, for example when the organization is out of credits or has reached a spend limit.

            - `BetaManagedAgentsReadToolConfig object`

              Configuration for the read tool.

              - `type: "read"`

              - `enabled: boolean`

              - `name: "read"`

              - `permission_policy: BetaManagedAgentsAlwaysAllowPolicy or BetaManagedAgentsAlwaysAskPolicy or BetaManagedAgentsAutoPolicy`

                Permission policy for tool execution.

                - `BetaManagedAgentsAlwaysAllowPolicy object`

                  Tool calls are automatically approved without user confirmation.

                - `BetaManagedAgentsAlwaysAskPolicy object`

                  Tool calls require user confirmation before execution.

                - `BetaManagedAgentsAutoPolicy object`

                  The server decides each tool call individually: it judges, from the tool, its input, and the session content so far, whether the call is safe to execute or high-risk, and evaluates it to allow when judged safe and to deny when judged high-risk. A call the server cannot reach a judgement on evaluates to ask, or for some causes to deny, for example when the organization is out of credits or has reached a spend limit.

            - `BetaManagedAgentsWriteToolConfig object`

              Configuration for the write tool.

              - `type: "write"`

              - `enabled: boolean`

              - `name: "write"`

              - `permission_policy: BetaManagedAgentsAlwaysAllowPolicy or BetaManagedAgentsAlwaysAskPolicy or BetaManagedAgentsAutoPolicy`

                Permission policy for tool execution.

                - `BetaManagedAgentsAlwaysAllowPolicy object`

                  Tool calls are automatically approved without user confirmation.

                - `BetaManagedAgentsAlwaysAskPolicy object`

                  Tool calls require user confirmation before execution.

                - `BetaManagedAgentsAutoPolicy object`

                  The server decides each tool call individually: it judges, from the tool, its input, and the session content so far, whether the call is safe to execute or high-risk, and evaluates it to allow when judged safe and to deny when judged high-risk. A call the server cannot reach a judgement on evaluates to ask, or for some causes to deny, for example when the organization is out of credits or has reached a spend limit.

            - `BetaManagedAgentsGlobToolConfig object`

              Configuration for the glob tool.

              - `type: "glob"`

              - `enabled: boolean`

              - `name: "glob"`

              - `permission_policy: BetaManagedAgentsAlwaysAllowPolicy or BetaManagedAgentsAlwaysAskPolicy or BetaManagedAgentsAutoPolicy`

                Permission policy for tool execution.

                - `BetaManagedAgentsAlwaysAllowPolicy object`

                  Tool calls are automatically approved without user confirmation.

                - `BetaManagedAgentsAlwaysAskPolicy object`

                  Tool calls require user confirmation before execution.

                - `BetaManagedAgentsAutoPolicy object`

                  The server decides each tool call individually: it judges, from the tool, its input, and the session content so far, whether the call is safe to execute or high-risk, and evaluates it to allow when judged safe and to deny when judged high-risk. A call the server cannot reach a judgement on evaluates to ask, or for some causes to deny, for example when the organization is out of credits or has reached a spend limit.

            - `BetaManagedAgentsGrepToolConfig object`

              Configuration for the grep tool.

              - `type: "grep"`

              - `enabled: boolean`

              - `name: "grep"`

              - `permission_policy: BetaManagedAgentsAlwaysAllowPolicy or BetaManagedAgentsAlwaysAskPolicy or BetaManagedAgentsAutoPolicy`

                Permission policy for tool execution.

                - `BetaManagedAgentsAlwaysAllowPolicy object`

                  Tool calls are automatically approved without user confirmation.

                - `BetaManagedAgentsAlwaysAskPolicy object`

                  Tool calls require user confirmation before execution.

                - `BetaManagedAgentsAutoPolicy object`

                  The server decides each tool call individually: it judges, from the tool, its input, and the session content so far, whether the call is safe to execute or high-risk, and evaluates it to allow when judged safe and to deny when judged high-risk. A call the server cannot reach a judgement on evaluates to ask, or for some causes to deny, for example when the organization is out of credits or has reached a spend limit.

            - `BetaManagedAgentsWebFetchToolConfig object`

              Configuration for the web_fetch tool.

              - `type: "web_fetch"`

              - `enabled: boolean`

              - `name: "web_fetch"`

              - `permission_policy: BetaManagedAgentsAlwaysAllowPolicy or BetaManagedAgentsAlwaysAskPolicy or BetaManagedAgentsAutoPolicy`

                Permission policy for tool execution.

                - `BetaManagedAgentsAlwaysAllowPolicy object`

                  Tool calls are automatically approved without user confirmation.

                - `BetaManagedAgentsAlwaysAskPolicy object`

                  Tool calls require user confirmation before execution.

                - `BetaManagedAgentsAutoPolicy object`

                  The server decides each tool call individually: it judges, from the tool, its input, and the session content so far, whether the call is safe to execute or high-risk, and evaluates it to allow when judged safe and to deny when judged high-risk. A call the server cannot reach a judgement on evaluates to ask, or for some causes to deny, for example when the organization is out of credits or has reached a spend limit.

              - `url_sources: BetaManagedAgentsWebFetchURLSources or null`

                Which sources contribute URLs the tool may fetch, always in the object form. Null when not set, which allows every source.

                - `client_tool_results: BetaManagedAgentsWebFetchURLSourceToolFilter or null`

                  Which custom tools' results contribute URLs that may be fetched. Null when not set, which allows every custom tool's results.

                  - `BetaManagedAgentsWebFetchURLSourceAll object`

                    Every URL from this source may be fetched. This is the default.

                    - `type: "all"`

                  - `BetaManagedAgentsWebFetchURLSourceNone object`

                    This source contributes no URLs that may be fetched.

                    - `type: "none"`

                  - `BetaManagedAgentsWebFetchURLSourceOnly object`

                    Only the named tools' results contribute URLs that may be fetched.

                    - `type: "only"`

                    - `tools: array of BetaManagedAgentsWebFetchURLSourceToolReference`

                      The tools whose results contribute. Between 1 and 128 entries, each with a different name. An empty list is rejected; use "none" to allow no tool's results.

                      - `type: "tool_reference"`

                        Must be "tool_reference".

                      - `name: string`

                        Name of the tool. Compared exactly, so upper and lower case letters are different.

                        minLength: 1, maxLength: 128

                  - `BetaManagedAgentsWebFetchURLSourceExcept object`

                    Every tool's results contribute URLs that may be fetched, except the named tools' results.

                    - `type: "except"`

                    - `tools: array of BetaManagedAgentsWebFetchURLSourceToolReference`

                      The tools whose results do not contribute. Between 1 and 128 entries, each with a different name. An empty list is rejected; use "all" to leave out no tool's results.

                      - `type: "tool_reference"`

                        Must be "tool_reference".

                      - `name: string`

                        Name of the tool. Compared exactly, so upper and lower case letters are different.

                        minLength: 1, maxLength: 128

                - `server_tool_results: BetaManagedAgentsWebFetchURLSourceToolFilter or null`

                  Which of the web_search and web_fetch tools' results contribute URLs that may be fetched. Null when not set, which allows both.

                - `user_input: BetaManagedAgentsWebFetchURLSourceUserInput or null`

                  Whether URLs in the text of user messages may be fetched. Null when not set, which allows them.

                  - `BetaManagedAgentsWebFetchURLSourceAll object`

                    Every URL from this source may be fetched. This is the default.

                  - `BetaManagedAgentsWebFetchURLSourceNone object`

                    This source contributes no URLs that may be fetched.

              - `allowed_domains: optional array of string`

              - `blocked_domains: optional array of string`

              - `max_content_tokens: optional number or null`

                format: int32

            - `BetaManagedAgentsWebSearchToolConfig object`

              Configuration for the web_search tool.

              - `type: "web_search"`

              - `enabled: boolean`

              - `name: "web_search"`

              - `permission_policy: BetaManagedAgentsAlwaysAllowPolicy or BetaManagedAgentsAlwaysAskPolicy or BetaManagedAgentsAutoPolicy`

                Permission policy for tool execution.

                - `BetaManagedAgentsAlwaysAllowPolicy object`

                  Tool calls are automatically approved without user confirmation.

                - `BetaManagedAgentsAlwaysAskPolicy object`

                  Tool calls require user confirmation before execution.

                - `BetaManagedAgentsAutoPolicy object`

                  The server decides each tool call individually: it judges, from the tool, its input, and the session content so far, whether the call is safe to execute or high-risk, and evaluates it to allow when judged safe and to deny when judged high-risk. A call the server cannot reach a judgement on evaluates to ask, or for some causes to deny, for example when the organization is out of credits or has reached a spend limit.

              - `allowed_domains: optional array of string`

              - `blocked_domains: optional array of string`

              - `user_location: optional BetaManagedAgentsUserLocation or null`

                Approximate user location for search result localization.

                - `type: "approximate"`

                  Location precision. Only "approximate" is supported.

                - `city: optional string or null`

                  City name.

                  minLength: 1, maxLength: 255

                - `country: optional string or null`

                  Two-letter ISO 3166-1 country code, uppercase.

                  pattern: ^[A-Z]{2}$

                - `region: optional string or null`

                  Region or state name.

                  minLength: 1, maxLength: 255

                - `timezone: optional string or null`

                  IANA timezone identifier, e.g. "America/Los_Angeles".

                  minLength: 1, maxLength: 255

          - `default_config: BetaManagedAgentsAgentToolsetDefaultConfig`

            Resolved default configuration for agent tools.

            - `enabled: boolean`

            - `permission_policy: BetaManagedAgentsAlwaysAllowPolicy or BetaManagedAgentsAlwaysAskPolicy or BetaManagedAgentsAutoPolicy`

              Permission policy for tool execution.

              - `BetaManagedAgentsAlwaysAllowPolicy object`

                Tool calls are automatically approved without user confirmation.

              - `BetaManagedAgentsAlwaysAskPolicy object`

                Tool calls require user confirmation before execution.

              - `BetaManagedAgentsAutoPolicy object`

                The server decides each tool call individually: it judges, from the tool, its input, and the session content so far, whether the call is safe to execute or high-risk, and evaluates it to allow when judged safe and to deny when judged high-risk. A call the server cannot reach a judgement on evaluates to ask, or for some causes to deny, for example when the organization is out of credits or has reached a spend limit.

        - `BetaManagedAgentsMCPToolset object`

          - `type: "mcp_toolset"`

          - `configs: array of BetaManagedAgentsMCPToolConfig`

            - `enabled: boolean`

            - `name: string`

            - `permission_policy: BetaManagedAgentsAlwaysAllowPolicy or BetaManagedAgentsAlwaysAskPolicy or BetaManagedAgentsAutoPolicy`

              Permission policy for tool execution.

              - `BetaManagedAgentsAlwaysAllowPolicy object`

                Tool calls are automatically approved without user confirmation.

              - `BetaManagedAgentsAlwaysAskPolicy object`

                Tool calls require user confirmation before execution.

              - `BetaManagedAgentsAutoPolicy object`

                The server decides each tool call individually: it judges, from the tool, its input, and the session content so far, whether the call is safe to execute or high-risk, and evaluates it to allow when judged safe and to deny when judged high-risk. A call the server cannot reach a judgement on evaluates to ask, or for some causes to deny, for example when the organization is out of credits or has reached a spend limit.

          - `default_config: BetaManagedAgentsMCPToolsetDefaultConfig`

            Resolved default configuration for all tools from an MCP server.

            - `enabled: boolean`

            - `permission_policy: BetaManagedAgentsAlwaysAllowPolicy or BetaManagedAgentsAlwaysAskPolicy or BetaManagedAgentsAutoPolicy`

              Permission policy for tool execution.

              - `BetaManagedAgentsAlwaysAllowPolicy object`

                Tool calls are automatically approved without user confirmation.

              - `BetaManagedAgentsAlwaysAskPolicy object`

                Tool calls require user confirmation before execution.

              - `BetaManagedAgentsAutoPolicy object`

                The server decides each tool call individually: it judges, from the tool, its input, and the session content so far, whether the call is safe to execute or high-risk, and evaluates it to allow when judged safe and to deny when judged high-risk. A call the server cannot reach a judgement on evaluates to ask, or for some causes to deny, for example when the organization is out of credits or has reached a spend limit.

          - `mcp_server_name: string`

        - `BetaManagedAgentsCustomTool object`

          A custom tool as returned in API responses.

          - `type: "custom"`

          - `description: string`

          - `input_schema: BetaManagedAgentsCustomToolInputSchema`

            JSON Schema for custom tool input parameters.

            - `type: "object"`

            - `properties: optional map[unknown] or null`

            - `required: optional array of string or null`

          - `name: string`

          - `permission_policy: optional BetaManagedAgentsAlwaysAllowPolicy or BetaManagedAgentsAlwaysAskPolicy or BetaManagedAgentsAutoPolicy`

            Permission policy for this tool. Can be absent when none was set, which means always_allow.

            - `BetaManagedAgentsAlwaysAllowPolicy object`

              Tool calls are automatically approved without user confirmation.

            - `BetaManagedAgentsAlwaysAskPolicy object`

              Tool calls require user confirmation before execution.

            - `BetaManagedAgentsAutoPolicy object`

              The server decides each tool call individually: it judges, from the tool, its input, and the session content so far, whether the call is safe to execute or high-risk, and evaluates it to allow when judged safe and to deny when judged high-risk. A call the server cannot reach a judgement on evaluates to ask, or for some causes to deny, for example when the organization is out of credits or has reached a spend limit.

        - `BetaManagedAgentsMemoryToolset20261030 object`

          The memory toolset of an agent, with every default filled in.

          - `type: "memory_toolset_20261030"`

          - `configs: array of BetaManagedAgentsMemoryToolConfig`

            The entries the request sent, in its order. Empty if it sent none.

            - `type: BetaManagedAgentsMemoryToolName`

              The same value as `name`.

              - `"memory_list"`

              - `"memory_read"`

              - `"memory_search"`

              - `"memory_write"`

              - `"memory_str_replace"`

              - `"memory_append"`

              - `"memory_delete"`

            - `enabled: boolean`

            - `name: BetaManagedAgentsMemoryToolName`

              Memory tool identifier. `memory_list`, `memory_read` and `memory_search` read. `memory_write`, `memory_str_replace`, `memory_append` and `memory_delete` write.

            - `permission_policy: BetaManagedAgentsAlwaysAllowPolicy or BetaManagedAgentsAlwaysAskPolicy or BetaManagedAgentsAutoPolicy`

              Permission policy for tool execution.

              - `BetaManagedAgentsAlwaysAllowPolicy object`

                Tool calls are automatically approved without user confirmation.

              - `BetaManagedAgentsAlwaysAskPolicy object`

                Tool calls require user confirmation before execution.

              - `BetaManagedAgentsAutoPolicy object`

                The server decides each tool call individually: it judges, from the tool, its input, and the session content so far, whether the call is safe to execute or high-risk, and evaluates it to allow when judged safe and to deny when judged high-risk. A call the server cannot reach a judgement on evaluates to ask, or for some causes to deny, for example when the organization is out of credits or has reached a spend limit.

          - `default_config: BetaManagedAgentsAgentToolsetDefaultConfig`

            Resolved default configuration for agent tools.

      - `version: number`

        Version of the agent the snapshot was taken from.

        format: int32

  - `archived_at: string or null`

    When the thread was archived. Null if not archived.

    format: date-time

  - `created_at: string`

    When the thread was created.

    format: date-time

  - `parent_thread_id: string or null`

    Parent thread that spawned this thread. Null for the primary thread.

    pattern: ^sthr_(local_)?01[1-9A-HJ-NP-Za-km-z]{22}$

  - `session_id: string`

    The session this thread belongs to.

  - `stats: BetaManagedAgentsSessionThreadStats or null`

    Timing statistics for this thread. Null until the thread first runs.

    - `active_seconds: optional number`

      Cumulative time in seconds the thread spent actively running. Excludes idle time.

      format: double

    - `duration_seconds: optional number`

      Elapsed time since thread creation in seconds. For archived threads, frozen at the final update.

      format: double

    - `startup_seconds: optional number`

      Time in seconds for the thread to begin running. Zero for child threads, which start immediately.

      format: double

  - `status: BetaManagedAgentsSessionThreadStatus`

    Current execution status of the thread.

    - `"running"`

    - `"idle"`

    - `"rescheduling"`

    - `"terminated"`

  - `updated_at: string`

    When the thread was last updated.

    format: date-time

  - `usage: BetaManagedAgentsSessionThreadUsage or null`

    Cumulative token usage for this thread. Null until the thread first runs.

    - `active_seconds: optional number`

      Cumulative time in seconds this thread spent in running status. Equal to `stats.active_seconds`; surfaced here so a thread's usage carries every quantity its cost is priced on.

      format: double

    - `cache_creation: optional BetaManagedAgentsCacheCreationUsage`

      Tokens used to create prompt cache entries, broken down by cache TTL.

      - `ephemeral_1h_input_tokens: optional number`

        Tokens used to create 1-hour ephemeral cache entries.

        format: int64

      - `ephemeral_5m_input_tokens: optional number`

        Tokens used to create 5-minute ephemeral cache entries.

        format: int64

    - `cache_read_input_tokens: optional number`

      Total tokens read from prompt cache.

      format: int64

    - `input_tokens: optional number`

      Total input tokens consumed across all turns.

      format: int64

    - `list_cost: optional BetaMonetaryAmount or null`

      Cumulative list cost of this thread across all turns, priced at public list rates. Absent until cost tracking is available for the thread. Each figure is rounded to the nearest cent independently and the session's aggregate `usage.list_cost` additionally includes session runtime, so per-thread costs do not sum exactly to the session figure; the session figure is authoritative and is what a budget is enforced against.

      - `amount: string`

        Amount in minor units of the currency, as an integer decimal string with no leading zeros: "2500" is $25.00 and "50" is fifty cents. A string rather than a number so no float rounding is ever applied.

        maxLength: 19, pattern: ^(0|[1-9]\d*)$

      - `currency: BetaCurrency`

        Uppercase ISO-4217 currency code. `USD` is the only currency currently supported; the accepted set is closed and grows only when a new currency is priced.

    - `output_tokens: optional number`

      Total output tokens generated across all turns.

      format: int64

    - `server_tool_use: optional BetaManagedAgentsServerToolUsage or null`

      Cumulative server-executed tool usage across all turns of this thread. Absent until server-tool tracking is available for the thread.

      - `web_fetch_requests: optional number`

        Number of server-executed web fetch requests.

        format: int32

      - `web_search_requests: optional number`

        Number of server-executed web search requests.

        format: int32

- `next_page: optional string`

  Opaque cursor for the next page. Omitted when there are no more results.

  pattern: ^page_[A-Za-z0-9_-]+$

#### Example

```bash
curl https://bedrock.$AWS_REGION.amazonaws.com/anthropic/v1/sessions/$SESSION_ID/threads \
    -H 'anthropic-version: 2026-10-21' \
    -H 'anthropic-beta: managed-agents-2026-04-01' \
    --aws-sigv4 "aws:amz:$AWS_REGION:bedrock" \
    --user "$AWS_ACCESS_KEY_ID:$AWS_SECRET_ACCESS_KEY" \
    -H "x-amz-security-token: $AWS_SESSION_TOKEN"
```

##### Response (200)

```json
{
  "data": [
    {
      "id": "sthr_011CZkZVWa6oJjw1rgXZpnBt",
      "agent": {
        "id": "agent_011CZkYqphY8vELVzwCUpqiQ",
        "description": "A focused research subagent.",
        "mcp_servers": [],
        "model": {
          "id": "us.anthropic.claude-sonnet-5-5",
          "effort": {
            "type": "low"
          },
          "inference_geo": "inference_geo",
          "speed": "standard"
        },
        "name": "Researcher",
        "skills": [],
        "system": "You are a research subagent that gathers and summarises sources for the coordinating agent.",
        "tools": [
          {
            "configs": [],
            "default_config": {
              "enabled": true,
              "permission_policy": {
                "type": "always_ask"
              }
            },
            "type": "agent_toolset_20260401"
          }
        ],
        "type": "agent",
        "version": 1
      },
      "archived_at": null,
      "created_at": "2026-03-15T10:00:00Z",
      "parent_thread_id": null,
      "session_id": "sesn_011CZkZAtmR3yMPDzynEDxu7",
      "stats": {
        "active_seconds": 0,
        "duration_seconds": 0,
        "startup_seconds": 0
      },
      "status": "idle",
      "type": "session_thread",
      "updated_at": "2026-03-15T10:00:00Z",
      "usage": {
        "active_seconds": 0,
        "cache_creation": {
          "ephemeral_1h_input_tokens": 0,
          "ephemeral_5m_input_tokens": 0
        },
        "cache_read_input_tokens": 0,
        "input_tokens": 0,
        "list_cost": {
          "amount": "2500",
          "currency": "USD"
        },
        "output_tokens": 0,
        "server_tool_use": {
          "web_fetch_requests": 0,
          "web_search_requests": 3
        }
      }
    }
  ],
  "next_page": "page_N"
}
```

### Get Session Thread

**GET** `/anthropic/v1/sessions/{session_id}/threads/{thread_id}`

Get Session Thread

#### Path parameters

- `session_id: string`

  Unique identifier of the session the thread belongs to.

- `thread_id: string`

  Unique identifier of the thread to retrieve.

#### Headers

- `"anthropic-version": optional string`

  The version of the Claude API you want to use.

  Read more about versioning and our version history [here](https://platform.claude.com/docs/en/api/versioning?sdk=http).

- `"anthropic-beta": optional array of AnthropicBeta`

  This endpoint is in beta: requests must send `managed-agents-2026-04-01` in this header.

  - `string`

  - `"computer-use-2024-10-22"`

  - `"computer-use-2025-01-24"`

  - `"output-128k-2025-02-19"`

  - `"mcp-client-2025-04-04"`

  - `"mcp-client-2025-11-20"`

  - `"dev-full-thinking-2025-05-14"`

  - `"interleaved-thinking-2025-05-14"`

  - `"code-execution-2025-05-22"`

  - `"context-1m-2025-08-07"`

  - `"context-management-2025-06-27"`

  - `"model-context-window-exceeded-2025-08-26"`

  - `"fast-mode-2026-02-01"`

  - `"output-300k-2026-03-24"`

  - `"user-profiles-2026-03-24"`

  - `"user-profiles-2026-08-18"`

  - `"user-profiles-2026-09-04"`

  - `"advisor-tool-2026-03-01"`

  - `"managed-agents-2026-04-01"`

  - `"dreaming-2026-04-21"`

  - `"thinking-token-count-2026-05-13"`

  - `"server-side-fallback-2026-06-01"`

  - `"server-side-fallback-2026-07-01"`

  - `"fallback-credit-2026-06-01"`

  - `"fallback-credit-2026-07-01"`

  - `"agent-memory-2026-07-22"`

  - `"mid-conversation-tool-changes-2026-07-01"`

  - `"compact-2026-01-12"`

  - `"computer-use-2025-11-24"`

  - `"mcp-tunnels-2026-06-22"`

  - `"structured-outputs-2025-11-13"`

  - `"task-budgets-2026-03-13"`

  - `"thinking-display-updates-2026-08-18"`

  - `"mid-conversation-output-config-2026-07-01"`

  - `"thinking-binding-controls-2026-08-01"`

  - `"mid-conversation-system-clear-at-2026-08-21"`

  - `"compact-2026-09-04"`

  - `"inline-tools-2026-09-15"`

  - `"mcp-client-2026-09-15"`

  - `"ce-plugins-2026-09-01"`

  - `"spend-limit-reads-2026-09-26"`

  - `"telemetry-destinations-2026-08-11"`

  - `"webhooks-2026-10-07"`

  - `"admin-user-sign-out-2026-10-08"`

  - `"message-threads-2026-08-12"`

  - `"analytics-usage-cost-2026-08-24"`

  - `"experimental-claude-tag-2026-10-21"`

  - `"admin-ip-allowlist-2026-10-22"`

  - `"ce-claude-code-managed-settings-2026-10-06"`

  - `"ce-connectors-2026-09-16"`

  - `"ce-project-tags-2026-10-09"`

  - `"efs-2026-10-01"`

  - `"google-managed-data-controls-2026-09-01"`

  - `"mcp-client-2026-11-21"`

  - `"platform-efs-attestation-2026-11-05"`

  - `"resumption-2026-10-08"`

  - `"thinking-display-titles-2026-12-01"`

  - `"user-profiles-billing-2026-10-01"`

#### Returns

- `BetaManagedAgentsBedrockSessionThread object`

  An execution thread within a `session` on Amazon Bedrock. Each session has one primary thread plus zero or more child threads.

  - `type: "session_thread"`

  - `id: string`

    Unique identifier for this thread.

    pattern: ^sthr_(local_)?01[1-9A-HJ-NP-Za-km-z]{22}$

  - `agent: BetaManagedAgentsBedrockSessionThreadAgentEntry`

    Resolved agent definition for this thread. Snapshot of the agent at thread creation time.

    - `BetaManagedAgentsBedrockSessionThreadAgent object`

      Resolved `agent` definition for a single `session_thread` on Amazon Bedrock. Snapshot of the agent at thread creation time. The multiagent roster is not repeated here; read it from the session's `agent`.

      - `type: "agent"`

      - `id: string`

        Unique identifier of the agent.

      - `description: string or null`

        Description of what the agent does. Null if unset.

      - `mcp_servers: array of BetaManagedAgentsGatewayMCPServer`

        MCP servers the agent connects to.

        - `BetaManagedAgentsAWSAgentCoreGatewayMCPServer object`

          MCP server connection through an Amazon Bedrock AgentCore gateway as returned in API responses.

          - `type: "aws_agentcore_gateway"`

          - `gateway_arn: string`

            ARN of the gateway.

          - `name: string`

            Unique name of this server, referenced by mcp_toolset configurations.

      - `model: BetaManagedAgentsModelConfig`

        Model the agent uses.

        - `id: BetaManagedAgentsModel`

          The model that will power your agent.

          See [models](https://docs.anthropic.com/en/docs/models-overview) for additional details and options.

          - `"claude-opus-5-6"`

            Powerful intelligence for coding, knowledge work, and long-running agents

          - `"claude-sonnet-5-6"`

            Efficient model for coding and agents

          - `"claude-fable-5-2"`

            Built for the most ambitious work in coding, enterprise workflows, and the sciences

          - `"claude-haiku-5-5"`

            Fastest model for high-volume, real-time tasks

          - `"claude-sonnet-5-5"`

            Efficient model for coding and agents

          - `"claude-opus-5-5"`

            Powerful intelligence for coding, knowledge work, and long-running agents

          - `"claude-fable-5-1"`

            Frontier intelligence for ambitious tasks across coding, scientific discovery, and enterprise workflows

          - `"claude-sonnet-5"`

            Efficient model for coding and agents

          - `"claude-fable-5"`

            Next generation of intelligence for the hardest knowledge work and coding problems

          - `"claude-opus-5"`

            Powerful intelligence for long-running agents and coding

          - `"claude-opus-4-8"`

            Powerful intelligence for long-running agents and coding

          - `"claude-opus-4-7"`

            Powerful intelligence for long-running agents and coding

          - `"claude-opus-4-6"`

            Powerful intelligence for long-running agents and coding

          - `"claude-sonnet-4-6"`

            Best combination of speed and intelligence

          - `"claude-haiku-4-5"`

          - `"claude-haiku-4-5-20251001"`

          - `"claude-opus-4-5"`

            **Deprecated**: Will reach end-of-life on January 22, 2027. Please migrate to claude-opus-5-5. Visit https://docs.anthropic.com/en/docs/resources/model-deprecations for more information.

            Powerful intelligence for long-running agents and coding

          - `"claude-opus-4-5-20251101"`

            **Deprecated**: Will reach end-of-life on January 22, 2027. Please migrate to claude-opus-5-5. Visit https://docs.anthropic.com/en/docs/resources/model-deprecations for more information.

            Powerful intelligence for long-running agents and coding

          - `string`

        - `effort: optional BetaManagedAgentsEffortLow or BetaManagedAgentsEffortMedium or BetaManagedAgentsEffortHigh or 2 more`

          How hard Claude works on each inference call. One of `low`, `medium`, `high`, `xhigh`, `max`. Always present; resolved to the per-model default at save time when not supplied.

          - `BetaManagedAgentsEffortLow object`

            Low effort. Favors latency over reasoning depth.

            - `type: "low"`

          - `BetaManagedAgentsEffortMedium object`

            Medium effort. Balances latency and reasoning depth.

            - `type: "medium"`

          - `BetaManagedAgentsEffortHigh object`

            High effort. Favors reasoning depth.

            - `type: "high"`

          - `BetaManagedAgentsEffortXHigh object`

            Extra-high effort. Not all models accept this level.

            - `type: "xhigh"`

          - `BetaManagedAgentsEffortMax object`

            Maximum effort. Favors reasoning depth over latency.

            - `type: "max"`

        - `inference_geo: optional string`

          Geographic region for model inference. When unset, requests fall through to the workspace's default_inference_geo.

        - `speed: optional "standard" or "fast"`

          Inference speed mode. `fast` provides significantly faster output token generation at premium pricing. Defaults to `standard`. Not all models support `fast`; invalid combinations are rejected at create time.

          - `"standard"`

          - `"fast"`

      - `name: string`

        Human-readable name of the agent.

      - `skills: array of BetaManagedAgentsSandboxSkill`

        Folders of skills available to the agent, with `{session_id}` filled in.

        - `BetaManagedAgentsSandboxPathSkill object`

          A folder in the session's sandbox that contains skills, as returned in API responses.

          - `type: "sandbox_path"`

          - `path: string`

            Absolute path of the folder.

        - `BetaManagedAgentsS3MountSkill object`

          An S3 folder that contains skills, as returned in API responses.

          - `type: "s3_mount"`

          - `mount_path: string`

            Where the folder is mounted in the sandbox.

          - `region: string`

            AWS Region of the bucket.

          - `s3_uri: string`

            The S3 folder, with exactly one trailing `/`. `{session_id}` is returned as written.

      - `system: string or null`

        System prompt. Null if unset.

      - `tools: array of BetaManagedAgentsBedrockAgentTool`

        Tool configurations available to the agent.

        - `BetaManagedAgentsAgentToolset20260401 object`

          - `type: "agent_toolset_20260401"`

          - `configs: array of BetaManagedAgentsAgentToolConfig`

            - `BetaManagedAgentsBashToolConfig object`

              Configuration for the bash tool.

              - `type: "bash"`

              - `enabled: boolean`

              - `name: "bash"`

              - `permission_policy: BetaManagedAgentsAlwaysAllowPolicy or BetaManagedAgentsAlwaysAskPolicy or BetaManagedAgentsAutoPolicy`

                Permission policy for tool execution.

                - `BetaManagedAgentsAlwaysAllowPolicy object`

                  Tool calls are automatically approved without user confirmation.

                  - `type: "always_allow"`

                - `BetaManagedAgentsAlwaysAskPolicy object`

                  Tool calls require user confirmation before execution.

                  - `type: "always_ask"`

                - `BetaManagedAgentsAutoPolicy object`

                  The server decides each tool call individually: it judges, from the tool, its input, and the session content so far, whether the call is safe to execute or high-risk, and evaluates it to allow when judged safe and to deny when judged high-risk. A call the server cannot reach a judgement on evaluates to ask, or for some causes to deny, for example when the organization is out of credits or has reached a spend limit.

                  - `type: "auto"`

            - `BetaManagedAgentsEditToolConfig object`

              Configuration for the edit tool.

              - `type: "edit"`

              - `enabled: boolean`

              - `name: "edit"`

              - `permission_policy: BetaManagedAgentsAlwaysAllowPolicy or BetaManagedAgentsAlwaysAskPolicy or BetaManagedAgentsAutoPolicy`

                Permission policy for tool execution.

                - `BetaManagedAgentsAlwaysAllowPolicy object`

                  Tool calls are automatically approved without user confirmation.

                - `BetaManagedAgentsAlwaysAskPolicy object`

                  Tool calls require user confirmation before execution.

                - `BetaManagedAgentsAutoPolicy object`

                  The server decides each tool call individually: it judges, from the tool, its input, and the session content so far, whether the call is safe to execute or high-risk, and evaluates it to allow when judged safe and to deny when judged high-risk. A call the server cannot reach a judgement on evaluates to ask, or for some causes to deny, for example when the organization is out of credits or has reached a spend limit.

            - `BetaManagedAgentsReadToolConfig object`

              Configuration for the read tool.

              - `type: "read"`

              - `enabled: boolean`

              - `name: "read"`

              - `permission_policy: BetaManagedAgentsAlwaysAllowPolicy or BetaManagedAgentsAlwaysAskPolicy or BetaManagedAgentsAutoPolicy`

                Permission policy for tool execution.

                - `BetaManagedAgentsAlwaysAllowPolicy object`

                  Tool calls are automatically approved without user confirmation.

                - `BetaManagedAgentsAlwaysAskPolicy object`

                  Tool calls require user confirmation before execution.

                - `BetaManagedAgentsAutoPolicy object`

                  The server decides each tool call individually: it judges, from the tool, its input, and the session content so far, whether the call is safe to execute or high-risk, and evaluates it to allow when judged safe and to deny when judged high-risk. A call the server cannot reach a judgement on evaluates to ask, or for some causes to deny, for example when the organization is out of credits or has reached a spend limit.

            - `BetaManagedAgentsWriteToolConfig object`

              Configuration for the write tool.

              - `type: "write"`

              - `enabled: boolean`

              - `name: "write"`

              - `permission_policy: BetaManagedAgentsAlwaysAllowPolicy or BetaManagedAgentsAlwaysAskPolicy or BetaManagedAgentsAutoPolicy`

                Permission policy for tool execution.

                - `BetaManagedAgentsAlwaysAllowPolicy object`

                  Tool calls are automatically approved without user confirmation.

                - `BetaManagedAgentsAlwaysAskPolicy object`

                  Tool calls require user confirmation before execution.

                - `BetaManagedAgentsAutoPolicy object`

                  The server decides each tool call individually: it judges, from the tool, its input, and the session content so far, whether the call is safe to execute or high-risk, and evaluates it to allow when judged safe and to deny when judged high-risk. A call the server cannot reach a judgement on evaluates to ask, or for some causes to deny, for example when the organization is out of credits or has reached a spend limit.

            - `BetaManagedAgentsGlobToolConfig object`

              Configuration for the glob tool.

              - `type: "glob"`

              - `enabled: boolean`

              - `name: "glob"`

              - `permission_policy: BetaManagedAgentsAlwaysAllowPolicy or BetaManagedAgentsAlwaysAskPolicy or BetaManagedAgentsAutoPolicy`

                Permission policy for tool execution.

                - `BetaManagedAgentsAlwaysAllowPolicy object`

                  Tool calls are automatically approved without user confirmation.

                - `BetaManagedAgentsAlwaysAskPolicy object`

                  Tool calls require user confirmation before execution.

                - `BetaManagedAgentsAutoPolicy object`

                  The server decides each tool call individually: it judges, from the tool, its input, and the session content so far, whether the call is safe to execute or high-risk, and evaluates it to allow when judged safe and to deny when judged high-risk. A call the server cannot reach a judgement on evaluates to ask, or for some causes to deny, for example when the organization is out of credits or has reached a spend limit.

            - `BetaManagedAgentsGrepToolConfig object`

              Configuration for the grep tool.

              - `type: "grep"`

              - `enabled: boolean`

              - `name: "grep"`

              - `permission_policy: BetaManagedAgentsAlwaysAllowPolicy or BetaManagedAgentsAlwaysAskPolicy or BetaManagedAgentsAutoPolicy`

                Permission policy for tool execution.

                - `BetaManagedAgentsAlwaysAllowPolicy object`

                  Tool calls are automatically approved without user confirmation.

                - `BetaManagedAgentsAlwaysAskPolicy object`

                  Tool calls require user confirmation before execution.

                - `BetaManagedAgentsAutoPolicy object`

                  The server decides each tool call individually: it judges, from the tool, its input, and the session content so far, whether the call is safe to execute or high-risk, and evaluates it to allow when judged safe and to deny when judged high-risk. A call the server cannot reach a judgement on evaluates to ask, or for some causes to deny, for example when the organization is out of credits or has reached a spend limit.

            - `BetaManagedAgentsWebFetchToolConfig object`

              Configuration for the web_fetch tool.

              - `type: "web_fetch"`

              - `enabled: boolean`

              - `name: "web_fetch"`

              - `permission_policy: BetaManagedAgentsAlwaysAllowPolicy or BetaManagedAgentsAlwaysAskPolicy or BetaManagedAgentsAutoPolicy`

                Permission policy for tool execution.

                - `BetaManagedAgentsAlwaysAllowPolicy object`

                  Tool calls are automatically approved without user confirmation.

                - `BetaManagedAgentsAlwaysAskPolicy object`

                  Tool calls require user confirmation before execution.

                - `BetaManagedAgentsAutoPolicy object`

                  The server decides each tool call individually: it judges, from the tool, its input, and the session content so far, whether the call is safe to execute or high-risk, and evaluates it to allow when judged safe and to deny when judged high-risk. A call the server cannot reach a judgement on evaluates to ask, or for some causes to deny, for example when the organization is out of credits or has reached a spend limit.

              - `url_sources: BetaManagedAgentsWebFetchURLSources or null`

                Which sources contribute URLs the tool may fetch, always in the object form. Null when not set, which allows every source.

                - `client_tool_results: BetaManagedAgentsWebFetchURLSourceToolFilter or null`

                  Which custom tools' results contribute URLs that may be fetched. Null when not set, which allows every custom tool's results.

                  - `BetaManagedAgentsWebFetchURLSourceAll object`

                    Every URL from this source may be fetched. This is the default.

                    - `type: "all"`

                  - `BetaManagedAgentsWebFetchURLSourceNone object`

                    This source contributes no URLs that may be fetched.

                    - `type: "none"`

                  - `BetaManagedAgentsWebFetchURLSourceOnly object`

                    Only the named tools' results contribute URLs that may be fetched.

                    - `type: "only"`

                    - `tools: array of BetaManagedAgentsWebFetchURLSourceToolReference`

                      The tools whose results contribute. Between 1 and 128 entries, each with a different name. An empty list is rejected; use "none" to allow no tool's results.

                      - `type: "tool_reference"`

                        Must be "tool_reference".

                      - `name: string`

                        Name of the tool. Compared exactly, so upper and lower case letters are different.

                        minLength: 1, maxLength: 128

                  - `BetaManagedAgentsWebFetchURLSourceExcept object`

                    Every tool's results contribute URLs that may be fetched, except the named tools' results.

                    - `type: "except"`

                    - `tools: array of BetaManagedAgentsWebFetchURLSourceToolReference`

                      The tools whose results do not contribute. Between 1 and 128 entries, each with a different name. An empty list is rejected; use "all" to leave out no tool's results.

                      - `type: "tool_reference"`

                        Must be "tool_reference".

                      - `name: string`

                        Name of the tool. Compared exactly, so upper and lower case letters are different.

                        minLength: 1, maxLength: 128

                - `server_tool_results: BetaManagedAgentsWebFetchURLSourceToolFilter or null`

                  Which of the web_search and web_fetch tools' results contribute URLs that may be fetched. Null when not set, which allows both.

                - `user_input: BetaManagedAgentsWebFetchURLSourceUserInput or null`

                  Whether URLs in the text of user messages may be fetched. Null when not set, which allows them.

                  - `BetaManagedAgentsWebFetchURLSourceAll object`

                    Every URL from this source may be fetched. This is the default.

                  - `BetaManagedAgentsWebFetchURLSourceNone object`

                    This source contributes no URLs that may be fetched.

              - `allowed_domains: optional array of string`

              - `blocked_domains: optional array of string`

              - `max_content_tokens: optional number or null`

                format: int32

            - `BetaManagedAgentsWebSearchToolConfig object`

              Configuration for the web_search tool.

              - `type: "web_search"`

              - `enabled: boolean`

              - `name: "web_search"`

              - `permission_policy: BetaManagedAgentsAlwaysAllowPolicy or BetaManagedAgentsAlwaysAskPolicy or BetaManagedAgentsAutoPolicy`

                Permission policy for tool execution.

                - `BetaManagedAgentsAlwaysAllowPolicy object`

                  Tool calls are automatically approved without user confirmation.

                - `BetaManagedAgentsAlwaysAskPolicy object`

                  Tool calls require user confirmation before execution.

                - `BetaManagedAgentsAutoPolicy object`

                  The server decides each tool call individually: it judges, from the tool, its input, and the session content so far, whether the call is safe to execute or high-risk, and evaluates it to allow when judged safe and to deny when judged high-risk. A call the server cannot reach a judgement on evaluates to ask, or for some causes to deny, for example when the organization is out of credits or has reached a spend limit.

              - `allowed_domains: optional array of string`

              - `blocked_domains: optional array of string`

              - `user_location: optional BetaManagedAgentsUserLocation or null`

                Approximate user location for search result localization.

                - `type: "approximate"`

                  Location precision. Only "approximate" is supported.

                - `city: optional string or null`

                  City name.

                  minLength: 1, maxLength: 255

                - `country: optional string or null`

                  Two-letter ISO 3166-1 country code, uppercase.

                  pattern: ^[A-Z]{2}$

                - `region: optional string or null`

                  Region or state name.

                  minLength: 1, maxLength: 255

                - `timezone: optional string or null`

                  IANA timezone identifier, e.g. "America/Los_Angeles".

                  minLength: 1, maxLength: 255

          - `default_config: BetaManagedAgentsAgentToolsetDefaultConfig`

            Resolved default configuration for agent tools.

            - `enabled: boolean`

            - `permission_policy: BetaManagedAgentsAlwaysAllowPolicy or BetaManagedAgentsAlwaysAskPolicy or BetaManagedAgentsAutoPolicy`

              Permission policy for tool execution.

              - `BetaManagedAgentsAlwaysAllowPolicy object`

                Tool calls are automatically approved without user confirmation.

              - `BetaManagedAgentsAlwaysAskPolicy object`

                Tool calls require user confirmation before execution.

              - `BetaManagedAgentsAutoPolicy object`

                The server decides each tool call individually: it judges, from the tool, its input, and the session content so far, whether the call is safe to execute or high-risk, and evaluates it to allow when judged safe and to deny when judged high-risk. A call the server cannot reach a judgement on evaluates to ask, or for some causes to deny, for example when the organization is out of credits or has reached a spend limit.

        - `BetaManagedAgentsMCPToolset object`

          - `type: "mcp_toolset"`

          - `configs: array of BetaManagedAgentsMCPToolConfig`

            - `enabled: boolean`

            - `name: string`

            - `permission_policy: BetaManagedAgentsAlwaysAllowPolicy or BetaManagedAgentsAlwaysAskPolicy or BetaManagedAgentsAutoPolicy`

              Permission policy for tool execution.

              - `BetaManagedAgentsAlwaysAllowPolicy object`

                Tool calls are automatically approved without user confirmation.

              - `BetaManagedAgentsAlwaysAskPolicy object`

                Tool calls require user confirmation before execution.

              - `BetaManagedAgentsAutoPolicy object`

                The server decides each tool call individually: it judges, from the tool, its input, and the session content so far, whether the call is safe to execute or high-risk, and evaluates it to allow when judged safe and to deny when judged high-risk. A call the server cannot reach a judgement on evaluates to ask, or for some causes to deny, for example when the organization is out of credits or has reached a spend limit.

          - `default_config: BetaManagedAgentsMCPToolsetDefaultConfig`

            Resolved default configuration for all tools from an MCP server.

            - `enabled: boolean`

            - `permission_policy: BetaManagedAgentsAlwaysAllowPolicy or BetaManagedAgentsAlwaysAskPolicy or BetaManagedAgentsAutoPolicy`

              Permission policy for tool execution.

              - `BetaManagedAgentsAlwaysAllowPolicy object`

                Tool calls are automatically approved without user confirmation.

              - `BetaManagedAgentsAlwaysAskPolicy object`

                Tool calls require user confirmation before execution.

              - `BetaManagedAgentsAutoPolicy object`

                The server decides each tool call individually: it judges, from the tool, its input, and the session content so far, whether the call is safe to execute or high-risk, and evaluates it to allow when judged safe and to deny when judged high-risk. A call the server cannot reach a judgement on evaluates to ask, or for some causes to deny, for example when the organization is out of credits or has reached a spend limit.

          - `mcp_server_name: string`

        - `BetaManagedAgentsCustomTool object`

          A custom tool as returned in API responses.

          - `type: "custom"`

          - `description: string`

          - `input_schema: BetaManagedAgentsCustomToolInputSchema`

            JSON Schema for custom tool input parameters.

            - `type: "object"`

            - `properties: optional map[unknown] or null`

            - `required: optional array of string or null`

          - `name: string`

          - `permission_policy: optional BetaManagedAgentsAlwaysAllowPolicy or BetaManagedAgentsAlwaysAskPolicy or BetaManagedAgentsAutoPolicy`

            Permission policy for this tool. Can be absent when none was set, which means always_allow.

            - `BetaManagedAgentsAlwaysAllowPolicy object`

              Tool calls are automatically approved without user confirmation.

            - `BetaManagedAgentsAlwaysAskPolicy object`

              Tool calls require user confirmation before execution.

            - `BetaManagedAgentsAutoPolicy object`

              The server decides each tool call individually: it judges, from the tool, its input, and the session content so far, whether the call is safe to execute or high-risk, and evaluates it to allow when judged safe and to deny when judged high-risk. A call the server cannot reach a judgement on evaluates to ask, or for some causes to deny, for example when the organization is out of credits or has reached a spend limit.

        - `BetaManagedAgentsMemoryToolset20261030 object`

          The memory toolset of an agent, with every default filled in.

          - `type: "memory_toolset_20261030"`

          - `configs: array of BetaManagedAgentsMemoryToolConfig`

            The entries the request sent, in its order. Empty if it sent none.

            - `type: BetaManagedAgentsMemoryToolName`

              The same value as `name`.

              - `"memory_list"`

              - `"memory_read"`

              - `"memory_search"`

              - `"memory_write"`

              - `"memory_str_replace"`

              - `"memory_append"`

              - `"memory_delete"`

            - `enabled: boolean`

            - `name: BetaManagedAgentsMemoryToolName`

              Memory tool identifier. `memory_list`, `memory_read` and `memory_search` read. `memory_write`, `memory_str_replace`, `memory_append` and `memory_delete` write.

            - `permission_policy: BetaManagedAgentsAlwaysAllowPolicy or BetaManagedAgentsAlwaysAskPolicy or BetaManagedAgentsAutoPolicy`

              Permission policy for tool execution.

              - `BetaManagedAgentsAlwaysAllowPolicy object`

                Tool calls are automatically approved without user confirmation.

              - `BetaManagedAgentsAlwaysAskPolicy object`

                Tool calls require user confirmation before execution.

              - `BetaManagedAgentsAutoPolicy object`

                The server decides each tool call individually: it judges, from the tool, its input, and the session content so far, whether the call is safe to execute or high-risk, and evaluates it to allow when judged safe and to deny when judged high-risk. A call the server cannot reach a judgement on evaluates to ask, or for some causes to deny, for example when the organization is out of credits or has reached a spend limit.

          - `default_config: BetaManagedAgentsAgentToolsetDefaultConfig`

            Resolved default configuration for agent tools.

      - `version: number`

        Version of the agent the snapshot was taken from.

        format: int32

  - `archived_at: string or null`

    When the thread was archived. Null if not archived.

    format: date-time

  - `created_at: string`

    When the thread was created.

    format: date-time

  - `parent_thread_id: string or null`

    Parent thread that spawned this thread. Null for the primary thread.

    pattern: ^sthr_(local_)?01[1-9A-HJ-NP-Za-km-z]{22}$

  - `session_id: string`

    The session this thread belongs to.

  - `stats: BetaManagedAgentsSessionThreadStats or null`

    Timing statistics for this thread. Null until the thread first runs.

    - `active_seconds: optional number`

      Cumulative time in seconds the thread spent actively running. Excludes idle time.

      format: double

    - `duration_seconds: optional number`

      Elapsed time since thread creation in seconds. For archived threads, frozen at the final update.

      format: double

    - `startup_seconds: optional number`

      Time in seconds for the thread to begin running. Zero for child threads, which start immediately.

      format: double

  - `status: BetaManagedAgentsSessionThreadStatus`

    Current execution status of the thread.

    - `"running"`

    - `"idle"`

    - `"rescheduling"`

    - `"terminated"`

  - `updated_at: string`

    When the thread was last updated.

    format: date-time

  - `usage: BetaManagedAgentsSessionThreadUsage or null`

    Cumulative token usage for this thread. Null until the thread first runs.

    - `active_seconds: optional number`

      Cumulative time in seconds this thread spent in running status. Equal to `stats.active_seconds`; surfaced here so a thread's usage carries every quantity its cost is priced on.

      format: double

    - `cache_creation: optional BetaManagedAgentsCacheCreationUsage`

      Tokens used to create prompt cache entries, broken down by cache TTL.

      - `ephemeral_1h_input_tokens: optional number`

        Tokens used to create 1-hour ephemeral cache entries.

        format: int64

      - `ephemeral_5m_input_tokens: optional number`

        Tokens used to create 5-minute ephemeral cache entries.

        format: int64

    - `cache_read_input_tokens: optional number`

      Total tokens read from prompt cache.

      format: int64

    - `input_tokens: optional number`

      Total input tokens consumed across all turns.

      format: int64

    - `list_cost: optional BetaMonetaryAmount or null`

      Cumulative list cost of this thread across all turns, priced at public list rates. Absent until cost tracking is available for the thread. Each figure is rounded to the nearest cent independently and the session's aggregate `usage.list_cost` additionally includes session runtime, so per-thread costs do not sum exactly to the session figure; the session figure is authoritative and is what a budget is enforced against.

      - `amount: string`

        Amount in minor units of the currency, as an integer decimal string with no leading zeros: "2500" is $25.00 and "50" is fifty cents. A string rather than a number so no float rounding is ever applied.

        maxLength: 19, pattern: ^(0|[1-9]\d*)$

      - `currency: BetaCurrency`

        Uppercase ISO-4217 currency code. `USD` is the only currency currently supported; the accepted set is closed and grows only when a new currency is priced.

    - `output_tokens: optional number`

      Total output tokens generated across all turns.

      format: int64

    - `server_tool_use: optional BetaManagedAgentsServerToolUsage or null`

      Cumulative server-executed tool usage across all turns of this thread. Absent until server-tool tracking is available for the thread.

      - `web_fetch_requests: optional number`

        Number of server-executed web fetch requests.

        format: int32

      - `web_search_requests: optional number`

        Number of server-executed web search requests.

        format: int32

#### Example

```bash
curl https://bedrock.$AWS_REGION.amazonaws.com/anthropic/v1/sessions/$SESSION_ID/threads/$THREAD_ID \
    -H 'anthropic-version: 2026-10-21' \
    -H 'anthropic-beta: managed-agents-2026-04-01' \
    --aws-sigv4 "aws:amz:$AWS_REGION:bedrock" \
    --user "$AWS_ACCESS_KEY_ID:$AWS_SECRET_ACCESS_KEY" \
    -H "x-amz-security-token: $AWS_SESSION_TOKEN"
```

##### Response (200)

```json
{
  "id": "sthr_011CZkZVWa6oJjw1rgXZpnBt",
  "agent": {
    "id": "agent_011CZkYqphY8vELVzwCUpqiQ",
    "description": "A focused research subagent.",
    "mcp_servers": [],
    "model": {
      "id": "us.anthropic.claude-sonnet-5-5",
      "effort": {
        "type": "low"
      },
      "inference_geo": "inference_geo",
      "speed": "standard"
    },
    "name": "Researcher",
    "skills": [],
    "system": "You are a research subagent that gathers and summarises sources for the coordinating agent.",
    "tools": [
      {
        "configs": [],
        "default_config": {
          "enabled": true,
          "permission_policy": {
            "type": "always_ask"
          }
        },
        "type": "agent_toolset_20260401"
      }
    ],
    "type": "agent",
    "version": 1
  },
  "archived_at": null,
  "created_at": "2026-03-15T10:00:00Z",
  "parent_thread_id": null,
  "session_id": "sesn_011CZkZAtmR3yMPDzynEDxu7",
  "stats": {
    "active_seconds": 0,
    "duration_seconds": 0,
    "startup_seconds": 0
  },
  "status": "idle",
  "type": "session_thread",
  "updated_at": "2026-03-15T10:00:00Z",
  "usage": {
    "active_seconds": 0,
    "cache_creation": {
      "ephemeral_1h_input_tokens": 0,
      "ephemeral_5m_input_tokens": 0
    },
    "cache_read_input_tokens": 0,
    "input_tokens": 0,
    "list_cost": {
      "amount": "2500",
      "currency": "USD"
    },
    "output_tokens": 0,
    "server_tool_use": {
      "web_fetch_requests": 0,
      "web_search_requests": 3
    }
  }
}
```

### Archive Session Thread

**POST** `/anthropic/v1/sessions/{session_id}/threads/{thread_id}/archive`

Archive Session Thread

#### Path parameters

- `session_id: string`

  Unique identifier of the session the thread belongs to.

- `thread_id: string`

  Unique identifier of the thread to archive.

#### Headers

- `"anthropic-version": optional string`

  The version of the Claude API you want to use.

  Read more about versioning and our version history [here](https://platform.claude.com/docs/en/api/versioning?sdk=http).

- `"anthropic-beta": optional array of AnthropicBeta`

  This endpoint is in beta: requests must send `managed-agents-2026-04-01` in this header.

  - `string`

  - `"computer-use-2024-10-22"`

  - `"computer-use-2025-01-24"`

  - `"output-128k-2025-02-19"`

  - `"mcp-client-2025-04-04"`

  - `"mcp-client-2025-11-20"`

  - `"dev-full-thinking-2025-05-14"`

  - `"interleaved-thinking-2025-05-14"`

  - `"code-execution-2025-05-22"`

  - `"context-1m-2025-08-07"`

  - `"context-management-2025-06-27"`

  - `"model-context-window-exceeded-2025-08-26"`

  - `"fast-mode-2026-02-01"`

  - `"output-300k-2026-03-24"`

  - `"user-profiles-2026-03-24"`

  - `"user-profiles-2026-08-18"`

  - `"user-profiles-2026-09-04"`

  - `"advisor-tool-2026-03-01"`

  - `"managed-agents-2026-04-01"`

  - `"dreaming-2026-04-21"`

  - `"thinking-token-count-2026-05-13"`

  - `"server-side-fallback-2026-06-01"`

  - `"server-side-fallback-2026-07-01"`

  - `"fallback-credit-2026-06-01"`

  - `"fallback-credit-2026-07-01"`

  - `"agent-memory-2026-07-22"`

  - `"mid-conversation-tool-changes-2026-07-01"`

  - `"compact-2026-01-12"`

  - `"computer-use-2025-11-24"`

  - `"mcp-tunnels-2026-06-22"`

  - `"structured-outputs-2025-11-13"`

  - `"task-budgets-2026-03-13"`

  - `"thinking-display-updates-2026-08-18"`

  - `"mid-conversation-output-config-2026-07-01"`

  - `"thinking-binding-controls-2026-08-01"`

  - `"mid-conversation-system-clear-at-2026-08-21"`

  - `"compact-2026-09-04"`

  - `"inline-tools-2026-09-15"`

  - `"mcp-client-2026-09-15"`

  - `"ce-plugins-2026-09-01"`

  - `"spend-limit-reads-2026-09-26"`

  - `"telemetry-destinations-2026-08-11"`

  - `"webhooks-2026-10-07"`

  - `"admin-user-sign-out-2026-10-08"`

  - `"message-threads-2026-08-12"`

  - `"analytics-usage-cost-2026-08-24"`

  - `"experimental-claude-tag-2026-10-21"`

  - `"admin-ip-allowlist-2026-10-22"`

  - `"ce-claude-code-managed-settings-2026-10-06"`

  - `"ce-connectors-2026-09-16"`

  - `"ce-project-tags-2026-10-09"`

  - `"efs-2026-10-01"`

  - `"google-managed-data-controls-2026-09-01"`

  - `"mcp-client-2026-11-21"`

  - `"platform-efs-attestation-2026-11-05"`

  - `"resumption-2026-10-08"`

  - `"thinking-display-titles-2026-12-01"`

  - `"user-profiles-billing-2026-10-01"`

#### Returns

- `BetaManagedAgentsBedrockSessionThread object`

  An execution thread within a `session` on Amazon Bedrock. Each session has one primary thread plus zero or more child threads.

  - `type: "session_thread"`

  - `id: string`

    Unique identifier for this thread.

    pattern: ^sthr_(local_)?01[1-9A-HJ-NP-Za-km-z]{22}$

  - `agent: BetaManagedAgentsBedrockSessionThreadAgentEntry`

    Resolved agent definition for this thread. Snapshot of the agent at thread creation time.

    - `BetaManagedAgentsBedrockSessionThreadAgent object`

      Resolved `agent` definition for a single `session_thread` on Amazon Bedrock. Snapshot of the agent at thread creation time. The multiagent roster is not repeated here; read it from the session's `agent`.

      - `type: "agent"`

      - `id: string`

        Unique identifier of the agent.

      - `description: string or null`

        Description of what the agent does. Null if unset.

      - `mcp_servers: array of BetaManagedAgentsGatewayMCPServer`

        MCP servers the agent connects to.

        - `BetaManagedAgentsAWSAgentCoreGatewayMCPServer object`

          MCP server connection through an Amazon Bedrock AgentCore gateway as returned in API responses.

          - `type: "aws_agentcore_gateway"`

          - `gateway_arn: string`

            ARN of the gateway.

          - `name: string`

            Unique name of this server, referenced by mcp_toolset configurations.

      - `model: BetaManagedAgentsModelConfig`

        Model the agent uses.

        - `id: BetaManagedAgentsModel`

          The model that will power your agent.

          See [models](https://docs.anthropic.com/en/docs/models-overview) for additional details and options.

          - `"claude-opus-5-6"`

            Powerful intelligence for coding, knowledge work, and long-running agents

          - `"claude-sonnet-5-6"`

            Efficient model for coding and agents

          - `"claude-fable-5-2"`

            Built for the most ambitious work in coding, enterprise workflows, and the sciences

          - `"claude-haiku-5-5"`

            Fastest model for high-volume, real-time tasks

          - `"claude-sonnet-5-5"`

            Efficient model for coding and agents

          - `"claude-opus-5-5"`

            Powerful intelligence for coding, knowledge work, and long-running agents

          - `"claude-fable-5-1"`

            Frontier intelligence for ambitious tasks across coding, scientific discovery, and enterprise workflows

          - `"claude-sonnet-5"`

            Efficient model for coding and agents

          - `"claude-fable-5"`

            Next generation of intelligence for the hardest knowledge work and coding problems

          - `"claude-opus-5"`

            Powerful intelligence for long-running agents and coding

          - `"claude-opus-4-8"`

            Powerful intelligence for long-running agents and coding

          - `"claude-opus-4-7"`

            Powerful intelligence for long-running agents and coding

          - `"claude-opus-4-6"`

            Powerful intelligence for long-running agents and coding

          - `"claude-sonnet-4-6"`

            Best combination of speed and intelligence

          - `"claude-haiku-4-5"`

          - `"claude-haiku-4-5-20251001"`

          - `"claude-opus-4-5"`

            **Deprecated**: Will reach end-of-life on January 22, 2027. Please migrate to claude-opus-5-5. Visit https://docs.anthropic.com/en/docs/resources/model-deprecations for more information.

            Powerful intelligence for long-running agents and coding

          - `"claude-opus-4-5-20251101"`

            **Deprecated**: Will reach end-of-life on January 22, 2027. Please migrate to claude-opus-5-5. Visit https://docs.anthropic.com/en/docs/resources/model-deprecations for more information.

            Powerful intelligence for long-running agents and coding

          - `string`

        - `effort: optional BetaManagedAgentsEffortLow or BetaManagedAgentsEffortMedium or BetaManagedAgentsEffortHigh or 2 more`

          How hard Claude works on each inference call. One of `low`, `medium`, `high`, `xhigh`, `max`. Always present; resolved to the per-model default at save time when not supplied.

          - `BetaManagedAgentsEffortLow object`

            Low effort. Favors latency over reasoning depth.

            - `type: "low"`

          - `BetaManagedAgentsEffortMedium object`

            Medium effort. Balances latency and reasoning depth.

            - `type: "medium"`

          - `BetaManagedAgentsEffortHigh object`

            High effort. Favors reasoning depth.

            - `type: "high"`

          - `BetaManagedAgentsEffortXHigh object`

            Extra-high effort. Not all models accept this level.

            - `type: "xhigh"`

          - `BetaManagedAgentsEffortMax object`

            Maximum effort. Favors reasoning depth over latency.

            - `type: "max"`

        - `inference_geo: optional string`

          Geographic region for model inference. When unset, requests fall through to the workspace's default_inference_geo.

        - `speed: optional "standard" or "fast"`

          Inference speed mode. `fast` provides significantly faster output token generation at premium pricing. Defaults to `standard`. Not all models support `fast`; invalid combinations are rejected at create time.

          - `"standard"`

          - `"fast"`

      - `name: string`

        Human-readable name of the agent.

      - `skills: array of BetaManagedAgentsSandboxSkill`

        Folders of skills available to the agent, with `{session_id}` filled in.

        - `BetaManagedAgentsSandboxPathSkill object`

          A folder in the session's sandbox that contains skills, as returned in API responses.

          - `type: "sandbox_path"`

          - `path: string`

            Absolute path of the folder.

        - `BetaManagedAgentsS3MountSkill object`

          An S3 folder that contains skills, as returned in API responses.

          - `type: "s3_mount"`

          - `mount_path: string`

            Where the folder is mounted in the sandbox.

          - `region: string`

            AWS Region of the bucket.

          - `s3_uri: string`

            The S3 folder, with exactly one trailing `/`. `{session_id}` is returned as written.

      - `system: string or null`

        System prompt. Null if unset.

      - `tools: array of BetaManagedAgentsBedrockAgentTool`

        Tool configurations available to the agent.

        - `BetaManagedAgentsAgentToolset20260401 object`

          - `type: "agent_toolset_20260401"`

          - `configs: array of BetaManagedAgentsAgentToolConfig`

            - `BetaManagedAgentsBashToolConfig object`

              Configuration for the bash tool.

              - `type: "bash"`

              - `enabled: boolean`

              - `name: "bash"`

              - `permission_policy: BetaManagedAgentsAlwaysAllowPolicy or BetaManagedAgentsAlwaysAskPolicy or BetaManagedAgentsAutoPolicy`

                Permission policy for tool execution.

                - `BetaManagedAgentsAlwaysAllowPolicy object`

                  Tool calls are automatically approved without user confirmation.

                  - `type: "always_allow"`

                - `BetaManagedAgentsAlwaysAskPolicy object`

                  Tool calls require user confirmation before execution.

                  - `type: "always_ask"`

                - `BetaManagedAgentsAutoPolicy object`

                  The server decides each tool call individually: it judges, from the tool, its input, and the session content so far, whether the call is safe to execute or high-risk, and evaluates it to allow when judged safe and to deny when judged high-risk. A call the server cannot reach a judgement on evaluates to ask, or for some causes to deny, for example when the organization is out of credits or has reached a spend limit.

                  - `type: "auto"`

            - `BetaManagedAgentsEditToolConfig object`

              Configuration for the edit tool.

              - `type: "edit"`

              - `enabled: boolean`

              - `name: "edit"`

              - `permission_policy: BetaManagedAgentsAlwaysAllowPolicy or BetaManagedAgentsAlwaysAskPolicy or BetaManagedAgentsAutoPolicy`

                Permission policy for tool execution.

                - `BetaManagedAgentsAlwaysAllowPolicy object`

                  Tool calls are automatically approved without user confirmation.

                - `BetaManagedAgentsAlwaysAskPolicy object`

                  Tool calls require user confirmation before execution.

                - `BetaManagedAgentsAutoPolicy object`

                  The server decides each tool call individually: it judges, from the tool, its input, and the session content so far, whether the call is safe to execute or high-risk, and evaluates it to allow when judged safe and to deny when judged high-risk. A call the server cannot reach a judgement on evaluates to ask, or for some causes to deny, for example when the organization is out of credits or has reached a spend limit.

            - `BetaManagedAgentsReadToolConfig object`

              Configuration for the read tool.

              - `type: "read"`

              - `enabled: boolean`

              - `name: "read"`

              - `permission_policy: BetaManagedAgentsAlwaysAllowPolicy or BetaManagedAgentsAlwaysAskPolicy or BetaManagedAgentsAutoPolicy`

                Permission policy for tool execution.

                - `BetaManagedAgentsAlwaysAllowPolicy object`

                  Tool calls are automatically approved without user confirmation.

                - `BetaManagedAgentsAlwaysAskPolicy object`

                  Tool calls require user confirmation before execution.

                - `BetaManagedAgentsAutoPolicy object`

                  The server decides each tool call individually: it judges, from the tool, its input, and the session content so far, whether the call is safe to execute or high-risk, and evaluates it to allow when judged safe and to deny when judged high-risk. A call the server cannot reach a judgement on evaluates to ask, or for some causes to deny, for example when the organization is out of credits or has reached a spend limit.

            - `BetaManagedAgentsWriteToolConfig object`

              Configuration for the write tool.

              - `type: "write"`

              - `enabled: boolean`

              - `name: "write"`

              - `permission_policy: BetaManagedAgentsAlwaysAllowPolicy or BetaManagedAgentsAlwaysAskPolicy or BetaManagedAgentsAutoPolicy`

                Permission policy for tool execution.

                - `BetaManagedAgentsAlwaysAllowPolicy object`

                  Tool calls are automatically approved without user confirmation.

                - `BetaManagedAgentsAlwaysAskPolicy object`

                  Tool calls require user confirmation before execution.

                - `BetaManagedAgentsAutoPolicy object`

                  The server decides each tool call individually: it judges, from the tool, its input, and the session content so far, whether the call is safe to execute or high-risk, and evaluates it to allow when judged safe and to deny when judged high-risk. A call the server cannot reach a judgement on evaluates to ask, or for some causes to deny, for example when the organization is out of credits or has reached a spend limit.

            - `BetaManagedAgentsGlobToolConfig object`

              Configuration for the glob tool.

              - `type: "glob"`

              - `enabled: boolean`

              - `name: "glob"`

              - `permission_policy: BetaManagedAgentsAlwaysAllowPolicy or BetaManagedAgentsAlwaysAskPolicy or BetaManagedAgentsAutoPolicy`

                Permission policy for tool execution.

                - `BetaManagedAgentsAlwaysAllowPolicy object`

                  Tool calls are automatically approved without user confirmation.

                - `BetaManagedAgentsAlwaysAskPolicy object`

                  Tool calls require user confirmation before execution.

                - `BetaManagedAgentsAutoPolicy object`

                  The server decides each tool call individually: it judges, from the tool, its input, and the session content so far, whether the call is safe to execute or high-risk, and evaluates it to allow when judged safe and to deny when judged high-risk. A call the server cannot reach a judgement on evaluates to ask, or for some causes to deny, for example when the organization is out of credits or has reached a spend limit.

            - `BetaManagedAgentsGrepToolConfig object`

              Configuration for the grep tool.

              - `type: "grep"`

              - `enabled: boolean`

              - `name: "grep"`

              - `permission_policy: BetaManagedAgentsAlwaysAllowPolicy or BetaManagedAgentsAlwaysAskPolicy or BetaManagedAgentsAutoPolicy`

                Permission policy for tool execution.

                - `BetaManagedAgentsAlwaysAllowPolicy object`

                  Tool calls are automatically approved without user confirmation.

                - `BetaManagedAgentsAlwaysAskPolicy object`

                  Tool calls require user confirmation before execution.

                - `BetaManagedAgentsAutoPolicy object`

                  The server decides each tool call individually: it judges, from the tool, its input, and the session content so far, whether the call is safe to execute or high-risk, and evaluates it to allow when judged safe and to deny when judged high-risk. A call the server cannot reach a judgement on evaluates to ask, or for some causes to deny, for example when the organization is out of credits or has reached a spend limit.

            - `BetaManagedAgentsWebFetchToolConfig object`

              Configuration for the web_fetch tool.

              - `type: "web_fetch"`

              - `enabled: boolean`

              - `name: "web_fetch"`

              - `permission_policy: BetaManagedAgentsAlwaysAllowPolicy or BetaManagedAgentsAlwaysAskPolicy or BetaManagedAgentsAutoPolicy`

                Permission policy for tool execution.

                - `BetaManagedAgentsAlwaysAllowPolicy object`

                  Tool calls are automatically approved without user confirmation.

                - `BetaManagedAgentsAlwaysAskPolicy object`

                  Tool calls require user confirmation before execution.

                - `BetaManagedAgentsAutoPolicy object`

                  The server decides each tool call individually: it judges, from the tool, its input, and the session content so far, whether the call is safe to execute or high-risk, and evaluates it to allow when judged safe and to deny when judged high-risk. A call the server cannot reach a judgement on evaluates to ask, or for some causes to deny, for example when the organization is out of credits or has reached a spend limit.

              - `url_sources: BetaManagedAgentsWebFetchURLSources or null`

                Which sources contribute URLs the tool may fetch, always in the object form. Null when not set, which allows every source.

                - `client_tool_results: BetaManagedAgentsWebFetchURLSourceToolFilter or null`

                  Which custom tools' results contribute URLs that may be fetched. Null when not set, which allows every custom tool's results.

                  - `BetaManagedAgentsWebFetchURLSourceAll object`

                    Every URL from this source may be fetched. This is the default.

                    - `type: "all"`

                  - `BetaManagedAgentsWebFetchURLSourceNone object`

                    This source contributes no URLs that may be fetched.

                    - `type: "none"`

                  - `BetaManagedAgentsWebFetchURLSourceOnly object`

                    Only the named tools' results contribute URLs that may be fetched.

                    - `type: "only"`

                    - `tools: array of BetaManagedAgentsWebFetchURLSourceToolReference`

                      The tools whose results contribute. Between 1 and 128 entries, each with a different name. An empty list is rejected; use "none" to allow no tool's results.

                      - `type: "tool_reference"`

                        Must be "tool_reference".

                      - `name: string`

                        Name of the tool. Compared exactly, so upper and lower case letters are different.

                        minLength: 1, maxLength: 128

                  - `BetaManagedAgentsWebFetchURLSourceExcept object`

                    Every tool's results contribute URLs that may be fetched, except the named tools' results.

                    - `type: "except"`

                    - `tools: array of BetaManagedAgentsWebFetchURLSourceToolReference`

                      The tools whose results do not contribute. Between 1 and 128 entries, each with a different name. An empty list is rejected; use "all" to leave out no tool's results.

                      - `type: "tool_reference"`

                        Must be "tool_reference".

                      - `name: string`

                        Name of the tool. Compared exactly, so upper and lower case letters are different.

                        minLength: 1, maxLength: 128

                - `server_tool_results: BetaManagedAgentsWebFetchURLSourceToolFilter or null`

                  Which of the web_search and web_fetch tools' results contribute URLs that may be fetched. Null when not set, which allows both.

                - `user_input: BetaManagedAgentsWebFetchURLSourceUserInput or null`

                  Whether URLs in the text of user messages may be fetched. Null when not set, which allows them.

                  - `BetaManagedAgentsWebFetchURLSourceAll object`

                    Every URL from this source may be fetched. This is the default.

                  - `BetaManagedAgentsWebFetchURLSourceNone object`

                    This source contributes no URLs that may be fetched.

              - `allowed_domains: optional array of string`

              - `blocked_domains: optional array of string`

              - `max_content_tokens: optional number or null`

                format: int32

            - `BetaManagedAgentsWebSearchToolConfig object`

              Configuration for the web_search tool.

              - `type: "web_search"`

              - `enabled: boolean`

              - `name: "web_search"`

              - `permission_policy: BetaManagedAgentsAlwaysAllowPolicy or BetaManagedAgentsAlwaysAskPolicy or BetaManagedAgentsAutoPolicy`

                Permission policy for tool execution.

                - `BetaManagedAgentsAlwaysAllowPolicy object`

                  Tool calls are automatically approved without user confirmation.

                - `BetaManagedAgentsAlwaysAskPolicy object`

                  Tool calls require user confirmation before execution.

                - `BetaManagedAgentsAutoPolicy object`

                  The server decides each tool call individually: it judges, from the tool, its input, and the session content so far, whether the call is safe to execute or high-risk, and evaluates it to allow when judged safe and to deny when judged high-risk. A call the server cannot reach a judgement on evaluates to ask, or for some causes to deny, for example when the organization is out of credits or has reached a spend limit.

              - `allowed_domains: optional array of string`

              - `blocked_domains: optional array of string`

              - `user_location: optional BetaManagedAgentsUserLocation or null`

                Approximate user location for search result localization.

                - `type: "approximate"`

                  Location precision. Only "approximate" is supported.

                - `city: optional string or null`

                  City name.

                  minLength: 1, maxLength: 255

                - `country: optional string or null`

                  Two-letter ISO 3166-1 country code, uppercase.

                  pattern: ^[A-Z]{2}$

                - `region: optional string or null`

                  Region or state name.

                  minLength: 1, maxLength: 255

                - `timezone: optional string or null`

                  IANA timezone identifier, e.g. "America/Los_Angeles".

                  minLength: 1, maxLength: 255

          - `default_config: BetaManagedAgentsAgentToolsetDefaultConfig`

            Resolved default configuration for agent tools.

            - `enabled: boolean`

            - `permission_policy: BetaManagedAgentsAlwaysAllowPolicy or BetaManagedAgentsAlwaysAskPolicy or BetaManagedAgentsAutoPolicy`

              Permission policy for tool execution.

              - `BetaManagedAgentsAlwaysAllowPolicy object`

                Tool calls are automatically approved without user confirmation.

              - `BetaManagedAgentsAlwaysAskPolicy object`

                Tool calls require user confirmation before execution.

              - `BetaManagedAgentsAutoPolicy object`

                The server decides each tool call individually: it judges, from the tool, its input, and the session content so far, whether the call is safe to execute or high-risk, and evaluates it to allow when judged safe and to deny when judged high-risk. A call the server cannot reach a judgement on evaluates to ask, or for some causes to deny, for example when the organization is out of credits or has reached a spend limit.

        - `BetaManagedAgentsMCPToolset object`

          - `type: "mcp_toolset"`

          - `configs: array of BetaManagedAgentsMCPToolConfig`

            - `enabled: boolean`

            - `name: string`

            - `permission_policy: BetaManagedAgentsAlwaysAllowPolicy or BetaManagedAgentsAlwaysAskPolicy or BetaManagedAgentsAutoPolicy`

              Permission policy for tool execution.

              - `BetaManagedAgentsAlwaysAllowPolicy object`

                Tool calls are automatically approved without user confirmation.

              - `BetaManagedAgentsAlwaysAskPolicy object`

                Tool calls require user confirmation before execution.

              - `BetaManagedAgentsAutoPolicy object`

                The server decides each tool call individually: it judges, from the tool, its input, and the session content so far, whether the call is safe to execute or high-risk, and evaluates it to allow when judged safe and to deny when judged high-risk. A call the server cannot reach a judgement on evaluates to ask, or for some causes to deny, for example when the organization is out of credits or has reached a spend limit.

          - `default_config: BetaManagedAgentsMCPToolsetDefaultConfig`

            Resolved default configuration for all tools from an MCP server.

            - `enabled: boolean`

            - `permission_policy: BetaManagedAgentsAlwaysAllowPolicy or BetaManagedAgentsAlwaysAskPolicy or BetaManagedAgentsAutoPolicy`

              Permission policy for tool execution.

              - `BetaManagedAgentsAlwaysAllowPolicy object`

                Tool calls are automatically approved without user confirmation.

              - `BetaManagedAgentsAlwaysAskPolicy object`

                Tool calls require user confirmation before execution.

              - `BetaManagedAgentsAutoPolicy object`

                The server decides each tool call individually: it judges, from the tool, its input, and the session content so far, whether the call is safe to execute or high-risk, and evaluates it to allow when judged safe and to deny when judged high-risk. A call the server cannot reach a judgement on evaluates to ask, or for some causes to deny, for example when the organization is out of credits or has reached a spend limit.

          - `mcp_server_name: string`

        - `BetaManagedAgentsCustomTool object`

          A custom tool as returned in API responses.

          - `type: "custom"`

          - `description: string`

          - `input_schema: BetaManagedAgentsCustomToolInputSchema`

            JSON Schema for custom tool input parameters.

            - `type: "object"`

            - `properties: optional map[unknown] or null`

            - `required: optional array of string or null`

          - `name: string`

          - `permission_policy: optional BetaManagedAgentsAlwaysAllowPolicy or BetaManagedAgentsAlwaysAskPolicy or BetaManagedAgentsAutoPolicy`

            Permission policy for this tool. Can be absent when none was set, which means always_allow.

            - `BetaManagedAgentsAlwaysAllowPolicy object`

              Tool calls are automatically approved without user confirmation.

            - `BetaManagedAgentsAlwaysAskPolicy object`

              Tool calls require user confirmation before execution.

            - `BetaManagedAgentsAutoPolicy object`

              The server decides each tool call individually: it judges, from the tool, its input, and the session content so far, whether the call is safe to execute or high-risk, and evaluates it to allow when judged safe and to deny when judged high-risk. A call the server cannot reach a judgement on evaluates to ask, or for some causes to deny, for example when the organization is out of credits or has reached a spend limit.

        - `BetaManagedAgentsMemoryToolset20261030 object`

          The memory toolset of an agent, with every default filled in.

          - `type: "memory_toolset_20261030"`

          - `configs: array of BetaManagedAgentsMemoryToolConfig`

            The entries the request sent, in its order. Empty if it sent none.

            - `type: BetaManagedAgentsMemoryToolName`

              The same value as `name`.

              - `"memory_list"`

              - `"memory_read"`

              - `"memory_search"`

              - `"memory_write"`

              - `"memory_str_replace"`

              - `"memory_append"`

              - `"memory_delete"`

            - `enabled: boolean`

            - `name: BetaManagedAgentsMemoryToolName`

              Memory tool identifier. `memory_list`, `memory_read` and `memory_search` read. `memory_write`, `memory_str_replace`, `memory_append` and `memory_delete` write.

            - `permission_policy: BetaManagedAgentsAlwaysAllowPolicy or BetaManagedAgentsAlwaysAskPolicy or BetaManagedAgentsAutoPolicy`

              Permission policy for tool execution.

              - `BetaManagedAgentsAlwaysAllowPolicy object`

                Tool calls are automatically approved without user confirmation.

              - `BetaManagedAgentsAlwaysAskPolicy object`

                Tool calls require user confirmation before execution.

              - `BetaManagedAgentsAutoPolicy object`

                The server decides each tool call individually: it judges, from the tool, its input, and the session content so far, whether the call is safe to execute or high-risk, and evaluates it to allow when judged safe and to deny when judged high-risk. A call the server cannot reach a judgement on evaluates to ask, or for some causes to deny, for example when the organization is out of credits or has reached a spend limit.

          - `default_config: BetaManagedAgentsAgentToolsetDefaultConfig`

            Resolved default configuration for agent tools.

      - `version: number`

        Version of the agent the snapshot was taken from.

        format: int32

  - `archived_at: string or null`

    When the thread was archived. Null if not archived.

    format: date-time

  - `created_at: string`

    When the thread was created.

    format: date-time

  - `parent_thread_id: string or null`

    Parent thread that spawned this thread. Null for the primary thread.

    pattern: ^sthr_(local_)?01[1-9A-HJ-NP-Za-km-z]{22}$

  - `session_id: string`

    The session this thread belongs to.

  - `stats: BetaManagedAgentsSessionThreadStats or null`

    Timing statistics for this thread. Null until the thread first runs.

    - `active_seconds: optional number`

      Cumulative time in seconds the thread spent actively running. Excludes idle time.

      format: double

    - `duration_seconds: optional number`

      Elapsed time since thread creation in seconds. For archived threads, frozen at the final update.

      format: double

    - `startup_seconds: optional number`

      Time in seconds for the thread to begin running. Zero for child threads, which start immediately.

      format: double

  - `status: BetaManagedAgentsSessionThreadStatus`

    Current execution status of the thread.

    - `"running"`

    - `"idle"`

    - `"rescheduling"`

    - `"terminated"`

  - `updated_at: string`

    When the thread was last updated.

    format: date-time

  - `usage: BetaManagedAgentsSessionThreadUsage or null`

    Cumulative token usage for this thread. Null until the thread first runs.

    - `active_seconds: optional number`

      Cumulative time in seconds this thread spent in running status. Equal to `stats.active_seconds`; surfaced here so a thread's usage carries every quantity its cost is priced on.

      format: double

    - `cache_creation: optional BetaManagedAgentsCacheCreationUsage`

      Tokens used to create prompt cache entries, broken down by cache TTL.

      - `ephemeral_1h_input_tokens: optional number`

        Tokens used to create 1-hour ephemeral cache entries.

        format: int64

      - `ephemeral_5m_input_tokens: optional number`

        Tokens used to create 5-minute ephemeral cache entries.

        format: int64

    - `cache_read_input_tokens: optional number`

      Total tokens read from prompt cache.

      format: int64

    - `input_tokens: optional number`

      Total input tokens consumed across all turns.

      format: int64

    - `list_cost: optional BetaMonetaryAmount or null`

      Cumulative list cost of this thread across all turns, priced at public list rates. Absent until cost tracking is available for the thread. Each figure is rounded to the nearest cent independently and the session's aggregate `usage.list_cost` additionally includes session runtime, so per-thread costs do not sum exactly to the session figure; the session figure is authoritative and is what a budget is enforced against.

      - `amount: string`

        Amount in minor units of the currency, as an integer decimal string with no leading zeros: "2500" is $25.00 and "50" is fifty cents. A string rather than a number so no float rounding is ever applied.

        maxLength: 19, pattern: ^(0|[1-9]\d*)$

      - `currency: BetaCurrency`

        Uppercase ISO-4217 currency code. `USD` is the only currency currently supported; the accepted set is closed and grows only when a new currency is priced.

    - `output_tokens: optional number`

      Total output tokens generated across all turns.

      format: int64

    - `server_tool_use: optional BetaManagedAgentsServerToolUsage or null`

      Cumulative server-executed tool usage across all turns of this thread. Absent until server-tool tracking is available for the thread.

      - `web_fetch_requests: optional number`

        Number of server-executed web fetch requests.

        format: int32

      - `web_search_requests: optional number`

        Number of server-executed web search requests.

        format: int32

#### Example

```bash
curl https://bedrock.$AWS_REGION.amazonaws.com/anthropic/v1/sessions/$SESSION_ID/threads/$THREAD_ID/archive \
    -X POST \
    -H 'anthropic-version: 2026-10-21' \
    -H 'anthropic-beta: managed-agents-2026-04-01' \
    --aws-sigv4 "aws:amz:$AWS_REGION:bedrock" \
    --user "$AWS_ACCESS_KEY_ID:$AWS_SECRET_ACCESS_KEY" \
    -H "x-amz-security-token: $AWS_SESSION_TOKEN"
```

##### Response (200)

```json
{
  "id": "sthr_011CZkZVWa6oJjw1rgXZpnBt",
  "agent": {
    "id": "agent_011CZkYqphY8vELVzwCUpqiQ",
    "description": "A focused research subagent.",
    "mcp_servers": [],
    "model": {
      "id": "us.anthropic.claude-sonnet-5-5",
      "effort": {
        "type": "low"
      },
      "inference_geo": "inference_geo",
      "speed": "standard"
    },
    "name": "Researcher",
    "skills": [],
    "system": "You are a research subagent that gathers and summarises sources for the coordinating agent.",
    "tools": [
      {
        "configs": [],
        "default_config": {
          "enabled": true,
          "permission_policy": {
            "type": "always_ask"
          }
        },
        "type": "agent_toolset_20260401"
      }
    ],
    "type": "agent",
    "version": 1
  },
  "archived_at": null,
  "created_at": "2026-03-15T10:00:00Z",
  "parent_thread_id": null,
  "session_id": "sesn_011CZkZAtmR3yMPDzynEDxu7",
  "stats": {
    "active_seconds": 0,
    "duration_seconds": 0,
    "startup_seconds": 0
  },
  "status": "idle",
  "type": "session_thread",
  "updated_at": "2026-03-15T10:00:00Z",
  "usage": {
    "active_seconds": 0,
    "cache_creation": {
      "ephemeral_1h_input_tokens": 0,
      "ephemeral_5m_input_tokens": 0
    },
    "cache_read_input_tokens": 0,
    "input_tokens": 0,
    "list_cost": {
      "amount": "2500",
      "currency": "USD"
    },
    "output_tokens": 0,
    "server_tool_use": {
      "web_fetch_requests": 0,
      "web_search_requests": 3
    }
  }
}
```

## Bedrock › Sessions › Threads › Events

### List Session Thread Events

**GET** `/anthropic/v1/sessions/{session_id}/threads/{thread_id}/events`

Lists the thread's events. The result of a built-in tool call can be a `user.tool_result` event or an `agent.tool_result` event, so handle both.

#### Path parameters

- `session_id: string`

  Unique identifier of the session the thread belongs to.

- `thread_id: string`

  Thread ID to list events for.

#### Query parameters

- `limit: optional number`

  Maximum results per page. Default 1000, maximum 1000.

  format: int32, maximum: 1000

- `page: optional string`

  Opaque pagination cursor from a previous response's `next_page`. Forward-only.

#### Headers

- `"anthropic-version": optional string`

  The version of the Claude API you want to use.

  Read more about versioning and our version history [here](https://platform.claude.com/docs/en/api/versioning?sdk=http).

- `"anthropic-beta": optional array of AnthropicBeta`

  This endpoint is in beta: requests must send `managed-agents-2026-04-01` in this header.

  - `string`

  - `"computer-use-2024-10-22"`

  - `"computer-use-2025-01-24"`

  - `"output-128k-2025-02-19"`

  - `"mcp-client-2025-04-04"`

  - `"mcp-client-2025-11-20"`

  - `"dev-full-thinking-2025-05-14"`

  - `"interleaved-thinking-2025-05-14"`

  - `"code-execution-2025-05-22"`

  - `"context-1m-2025-08-07"`

  - `"context-management-2025-06-27"`

  - `"model-context-window-exceeded-2025-08-26"`

  - `"fast-mode-2026-02-01"`

  - `"output-300k-2026-03-24"`

  - `"user-profiles-2026-03-24"`

  - `"user-profiles-2026-08-18"`

  - `"user-profiles-2026-09-04"`

  - `"advisor-tool-2026-03-01"`

  - `"managed-agents-2026-04-01"`

  - `"dreaming-2026-04-21"`

  - `"thinking-token-count-2026-05-13"`

  - `"server-side-fallback-2026-06-01"`

  - `"server-side-fallback-2026-07-01"`

  - `"fallback-credit-2026-06-01"`

  - `"fallback-credit-2026-07-01"`

  - `"agent-memory-2026-07-22"`

  - `"mid-conversation-tool-changes-2026-07-01"`

  - `"compact-2026-01-12"`

  - `"computer-use-2025-11-24"`

  - `"mcp-tunnels-2026-06-22"`

  - `"structured-outputs-2025-11-13"`

  - `"task-budgets-2026-03-13"`

  - `"thinking-display-updates-2026-08-18"`

  - `"mid-conversation-output-config-2026-07-01"`

  - `"thinking-binding-controls-2026-08-01"`

  - `"mid-conversation-system-clear-at-2026-08-21"`

  - `"compact-2026-09-04"`

  - `"inline-tools-2026-09-15"`

  - `"mcp-client-2026-09-15"`

  - `"ce-plugins-2026-09-01"`

  - `"spend-limit-reads-2026-09-26"`

  - `"telemetry-destinations-2026-08-11"`

  - `"webhooks-2026-10-07"`

  - `"admin-user-sign-out-2026-10-08"`

  - `"message-threads-2026-08-12"`

  - `"analytics-usage-cost-2026-08-24"`

  - `"experimental-claude-tag-2026-10-21"`

  - `"admin-ip-allowlist-2026-10-22"`

  - `"ce-claude-code-managed-settings-2026-10-06"`

  - `"ce-connectors-2026-09-16"`

  - `"ce-project-tags-2026-10-09"`

  - `"efs-2026-10-01"`

  - `"google-managed-data-controls-2026-09-01"`

  - `"mcp-client-2026-11-21"`

  - `"platform-efs-attestation-2026-11-05"`

  - `"resumption-2026-10-08"`

  - `"thinking-display-titles-2026-12-01"`

  - `"user-profiles-billing-2026-10-01"`

#### Returns

- `data: array of BetaManagedAgentsBedrockSessionEvent`

  Events for the thread, ordered by `processed_at`.

  - `BetaManagedAgentsBedrockUserMessageEvent object`

    A user message event in the session conversation.

    - `type: "user.message"`

    - `id: string`

      Unique identifier for this event.

      pattern: ^sevt_(local_)?01[1-9A-HJ-NP-Za-km-z]{22}$

    - `content: array of BetaManagedAgentsTextBlock or BetaManagedAgentsImageBlock or BetaManagedAgentsDocumentBlock or BetaManagedAgentsRedactedBlock`

      Array of content blocks comprising the user message.

      - `BetaManagedAgentsTextBlock object`

        Regular text content.

        - `type: "text"`

        - `text: string`

          The text content.

          minLength: 1

      - `BetaManagedAgentsImageBlock object`

        Image content specified directly as base64 data or as a reference via a URL.

        - `type: "image"`

        - `source: BetaManagedAgentsBase64ImageSource or BetaManagedAgentsURLImageSource or BetaManagedAgentsFileImageSource`

          The source of the image data.

          - `BetaManagedAgentsBase64ImageSource object`

            Base64-encoded image data.

            - `type: "base64"`

            - `data: string`

              Base64-encoded image data.

              minLength: 1

            - `media_type: string`

              MIME type of the image (e.g., "image/png", "image/jpeg", "image/gif", "image/webp").

              minLength: 1

          - `BetaManagedAgentsURLImageSource object`

            Image referenced by URL.

            - `type: "url"`

            - `url: string`

              URL of the image to fetch.

              minLength: 1

          - `BetaManagedAgentsFileImageSource object`

            Image referenced by file ID.

            - `type: "file"`

            - `file_id: string`

              ID of a previously uploaded file.

              minLength: 1

      - `BetaManagedAgentsDocumentBlock object`

        Document content, either specified directly as base64 data, as text, or as a reference via a URL.

        - `type: "document"`

        - `source: BetaManagedAgentsBase64DocumentSource or BetaManagedAgentsPlainTextDocumentSource or BetaManagedAgentsURLDocumentSource or BetaManagedAgentsFileDocumentSource`

          The source of the document data.

          - `BetaManagedAgentsBase64DocumentSource object`

            Base64-encoded document data.

            - `type: "base64"`

            - `data: string`

              Base64-encoded document data.

              minLength: 1

            - `media_type: string`

              MIME type of the document (e.g., "application/pdf").

              minLength: 1

          - `BetaManagedAgentsPlainTextDocumentSource object`

            Plain text document content.

            - `type: "text"`

            - `data: string`

              The plain text content.

              minLength: 1

            - `media_type: "text/plain"`

              MIME type of the text content. Must be "text/plain".

          - `BetaManagedAgentsURLDocumentSource object`

            Document referenced by URL.

            - `type: "url"`

            - `url: string`

              URL of the document to fetch.

              minLength: 1

          - `BetaManagedAgentsFileDocumentSource object`

            Document referenced by file ID.

            - `type: "file"`

            - `file_id: string`

              ID of a previously uploaded file.

              minLength: 1

        - `context: optional string or null`

          Additional context about the document for the model.

        - `title: optional string or null`

          The title of the document.

      - `BetaManagedAgentsRedactedBlock object`

        Placeholder for content withheld by Anthropic model policy.

        - `type: "redacted"`

    - `sent_by: BetaManagedAgentsCallerIdentity or null`

      The caller that sent this event. Null when no sender was recorded.

      - `BetaManagedAgentsPersonActor object`

        A person who signed in through an identity provider.

        - `type: "person_actor"`

        - `issuer: string`

          The person's identity provider.

          maxLength: 512

        - `subject: string`

          The person's subject at that identity provider.

          maxLength: 1024

      - `BetaManagedAgentsRoleActor object`

        An IAM role.

        - `type: "role_actor"`

        - `arn: string`

          The IAM role's ARN.

          maxLength: 768

        - `role_id: string`

          The IAM role's unique ID.

          maxLength: 128

      - `BetaManagedAgentsIAMUserActor object`

        An IAM user.

        - `type: "iam_user_actor"`

        - `arn: string`

          The IAM user's ARN at the time of the request. Renaming the user changes its ARN and not its ID.

          maxLength: 768

        - `iam_user_id: string`

          The IAM user's unique ID.

          maxLength: 128

      - `BetaManagedAgentsRootUserActor object`

        The root user of an AWS account.

        - `type: "root_user_actor"`

        - `arn: string`

          The root user's ARN.

          maxLength: 768

    - `processed_at: optional string`

      Timestamp when the agent finished processing this message. Omitted while the event is queued.

      format: date-time

  - `BetaManagedAgentsBedrockUserInterruptEvent object`

    An interrupt event that pauses agent execution and returns control to the user.

    - `type: "user.interrupt"`

    - `id: string`

      Unique identifier for this event.

      pattern: ^sevt_(local_)?01[1-9A-HJ-NP-Za-km-z]{22}$

    - `sent_by: BetaManagedAgentsCallerIdentity or null`

      The caller that sent this event. Null when no sender was recorded.

    - `processed_at: optional string`

      Timestamp when the interrupt was processed. Omitted while the event is queued.

      format: date-time

    - `session_thread_id: optional string`

      If absent, interrupts every non-archived thread in a multiagent session (or the primary alone in a single-agent session). If present, interrupts only the named thread.

      pattern: ^sthr_(local_)?01[1-9A-HJ-NP-Za-km-z]{22}$

  - `BetaManagedAgentsBedrockUserToolConfirmationEvent object`

    A tool confirmation event that approves or denies a pending tool execution.

    - `type: "user.tool_confirmation"`

    - `id: string`

      Unique identifier for this event.

      pattern: ^sevt_(local_)?01[1-9A-HJ-NP-Za-km-z]{22}$

    - `result: "allow" or "deny"`

      The confirmation result: 'allow' or 'deny'.

      - `"allow"`

      - `"deny"`

    - `sent_by: BetaManagedAgentsCallerIdentity or null`

      The caller that sent this event. Null when no sender was recorded.

    - `tool_use_id: string`

      The id of the `agent.tool_use`, `agent.mcp_tool_use` or `agent.custom_tool_use` event this confirmation answers. That event has `evaluated_permission` `ask`. A `session.status_idle` event's `stop_reason.event_ids` field can also list the id, but that event can come much later, or never.

      pattern: ^(sevt_|toolu_)[A-Za-z0-9_-]+$

    - `deny_message: optional string`

      Message providing context for a 'deny' decision.

    - `processed_at: optional string`

      Timestamp when the confirmation was processed. Omitted while the event is queued.

      format: date-time

    - `session_thread_id: optional string`

      Set by the server to the subagent thread this confirmation was routed to. Omitted when it was routed to the primary thread.

      pattern: ^sthr_(local_)?01[1-9A-HJ-NP-Za-km-z]{22}$

  - `BetaManagedAgentsBedrockUserCustomToolResultEvent object`

    Event sent by the client providing the result of a custom tool execution.

    - `type: "user.custom_tool_result"`

    - `id: string`

      Unique identifier for this event.

      pattern: ^sevt_(local_)?01[1-9A-HJ-NP-Za-km-z]{22}$

    - `custom_tool_use_id: string`

      The id of the `agent.custom_tool_use` event this result corresponds to. A `session.status_idle` event's `stop_reason.event_ids` field can also list the id, but that event can come much later, or never.

    - `sent_by: BetaManagedAgentsCallerIdentity or null`

      The caller that sent this event. Null when no sender was recorded.

    - `content: optional array of BetaManagedAgentsTextBlock or BetaManagedAgentsImageBlock or BetaManagedAgentsDocumentBlock or BetaManagedAgentsSearchResultBlock`

      The result content returned by the tool.

      - `BetaManagedAgentsTextBlock object`

        Regular text content.

      - `BetaManagedAgentsImageBlock object`

        Image content specified directly as base64 data or as a reference via a URL.

      - `BetaManagedAgentsDocumentBlock object`

        Document content, either specified directly as base64 data, as text, or as a reference via a URL.

      - `BetaManagedAgentsSearchResultBlock object`

        A block containing a web search result.

        - `type: "search_result"`

        - `citations: BetaManagedAgentsSearchResultCitations`

          Citation settings for this search result.

          - `enabled: boolean`

            Whether citations are enabled for this search result.

        - `content: array of BetaManagedAgentsSearchResultContent`

          Array of text content blocks from the search result.

          - `type: "text"`

          - `text: string`

            The text content.

            minLength: 1

        - `source: string`

          The URL source of the search result.

          minLength: 1

        - `title: string`

          The title of the search result.

          minLength: 1

    - `is_error: optional boolean`

      Whether the tool execution resulted in an error.

    - `processed_at: optional string`

      Timestamp when this result was processed. Omitted while the event is queued.

      format: date-time

    - `session_thread_id: optional string`

      Set by the server to the subagent thread this result was routed to. Omitted when it was routed to the primary thread.

      pattern: ^sthr_(local_)?01[1-9A-HJ-NP-Za-km-z]{22}$

  - `BetaManagedAgentsBedrockUserDefineOutcomeEvent object`

    A stored `user.define_outcome` event. It holds the server-generated `outcome_id` that the `span.outcome_evaluation_*` events reference. Amazon Bedrock does not support outcomes: a request that sends this event fails with a 400 error. When the error has details, `error.details.error_code` is `feature_unsupported_on_platform`.

    - `type: "user.define_outcome"`

    - `id: string`

      Unique identifier for this event.

      pattern: ^sevt_(local_)?01[1-9A-HJ-NP-Za-km-z]{22}$

    - `description: string`

      What the agent should produce. Copied from the input event.

    - `max_iterations: number or null`

      Evaluate-then-revise cycles before giving up. Null when the input event set none.

      format: int32

    - `outcome_id: string`

      Server-generated `outc_` ID for this outcome. Referenced by `span.outcome_evaluation_*` events and the session's `outcome_evaluations` list.

      pattern: ^outc_(local_)?01[1-9A-HJ-NP-Za-km-z]{22}$

    - `processed_at: string`

      The arrival time while the outcome waits, then the time the server processed the event.

      format: date-time

    - `rubric: BetaManagedAgentsFileRubric or BetaManagedAgentsTextRubric`

      How to grade the outcome.

      - `BetaManagedAgentsFileRubric object`

        Rubric referenced by a file uploaded via the Files API.

        - `type: "file"`

        - `file_id: string`

          ID of the rubric file.

      - `BetaManagedAgentsTextRubric object`

        Rubric content provided inline as text.

        - `type: "text"`

        - `content: string`

          Rubric content. Plain text or markdown — the grader treats it as freeform text.

    - `sent_by: BetaManagedAgentsCallerIdentity or null`

      The caller that sent this event. Null when no sender was recorded.

  - `BetaManagedAgentsUserToolResultEvent object`

    Event sent by the client providing the result of an agent-toolset tool execution. Only valid on `self_hosted` environments, where sandbox-routed tools are executed by the client rather than the server.

    - `type: "user.tool_result"`

    - `id: string`

      Unique identifier for this event.

    - `tool_use_id: string`

      The id of the `agent.tool_use` event this result corresponds to, which can be found in the last `session.status_idle` [event's](https://platform.claude.com/docs/en/api/beta/sessions/events/list?sdk=http#beta_managed_agents_session_requires_action.event_ids) `stop_reason.event_ids` field. If the session has `async_tools` enabled, the session may never enter the idle state, so watch for `agent.tool_use` events and not session status. Run a call only if its `evaluated_permission` is `allow`, or after a `user.tool_confirmation` allows it.

    - `content: optional array of BetaManagedAgentsTextBlock or BetaManagedAgentsImageBlock or BetaManagedAgentsDocumentBlock or BetaManagedAgentsSearchResultBlock`

      The result content returned by the tool.

      - `BetaManagedAgentsTextBlock object`

        Regular text content.

      - `BetaManagedAgentsImageBlock object`

        Image content specified directly as base64 data or as a reference via a URL.

      - `BetaManagedAgentsDocumentBlock object`

        Document content, either specified directly as base64 data, as text, or as a reference via a URL.

      - `BetaManagedAgentsSearchResultBlock object`

        A block containing a web search result.

    - `is_error: optional boolean or null`

      Whether the tool execution resulted in an error.

    - `processed_at: optional string or null`

      Timestamp when this result was processed.

      format: date-time

    - `session_thread_id: optional string or null`

      Set by the server to the subagent thread this result was routed to. Omitted when it was routed to the primary thread.

  - `BetaManagedAgentsBedrockSystemMessageEvent object`

    A mid-conversation system message event. Carries system-role content that is appended to the session as a `role: "system"` turn.

    - `type: "system.message"`

    - `id: string`

      Unique identifier for this event.

      pattern: ^sevt_(local_)?01[1-9A-HJ-NP-Za-km-z]{22}$

    - `content: array of BetaManagedAgentsSystemContentBlock`

      System content blocks. Text-only.

      - `type: "text"`

      - `text: string`

        The text content.

        minLength: 1

    - `sent_by: BetaManagedAgentsCallerIdentity or null`

      The caller that sent this event. Null when no sender was recorded.

    - `processed_at: optional string`

      Timestamp when this system message was processed. Omitted while the event is queued.

      format: date-time

  - `BetaManagedAgentsAgentCustomToolUseEvent object`

    Event emitted when the agent calls a custom tool. When `evaluated_permission` is present, act on it as soon as this event arrives, without waiting for `session.status_idle`: on `allow`, run the tool and send `user.custom_tool_result`; on `ask`, send `user.tool_confirmation`; on `deny`, do not run the tool. The session stays `running` while it has other work to do, so an idle event for this call can come much later, or never. When `evaluated_permission` is absent, no decision is shown and the server may have refused the call: run it only once a `session.status_idle` lists its id in `stop_reason.event_ids`, even if that takes a long time or never happens. In either case, the server can close a call before the client answers it, for example at an interrupt: a result for this event's id that the client did not send then appears on the thread that made the call. The call is then over: do not start the tool, stop it if it is running, and send nothing more for this id.

    - `type: "agent.custom_tool_use"`

    - `id: string`

      Unique identifier for this event.

    - `input: map[unknown]`

      Input parameters for the tool call.

    - `name: string`

      Name of the custom tool being called.

    - `processed_at: string`

      Timestamp when this tool use was processed.

      format: date-time

    - `evaluated_permission: optional BetaManagedAgentsAgentEvaluatedPermission`

      The server's permission decision for this call. allow: the call waits for the client to run the tool and send `user.custom_tool_result`. ask: the call waits for a `user.tool_confirmation` naming this event's id; if the client allows the call, it then runs the tool and sends `user.custom_tool_result` for the same id, and no new `agent.custom_tool_use` event comes for it. deny: the call is not for the client to run; the server closes it with an error result itself, and any result the client sends for this id has no effect. Can be absent, for example on events recorded before custom tools carried a permission policy. An absent value is not a decision, and the server may have refused the call: run such a call only once a `session.status_idle` lists its id in `stop_reason.event_ids`. If `evaluated_permission` is present, do not wait for an idle event.

      - `"allow"`

      - `"ask"`

      - `"deny"`

    - `evaluation: optional BetaManagedAgentsAgentToolEvaluation`

      Which resolved permission_policy produced evaluated_permission: always_allow, always_ask, or auto (with the server's per-invocation judgement). Absent when evaluated_permission is absent, and when the server refused the call before any policy applied (for example, the tool was removed from the session); such a refusal has evaluated_permission deny.

      - `BetaManagedAgentsAgentToolEvaluationAlwaysAllow object`

        The resolved permission_policy was always_allow; accompanies evaluated_permission "allow".

        - `type: "always_allow"`

      - `BetaManagedAgentsAgentToolEvaluationAlwaysAsk object`

        The resolved permission_policy was always_ask; accompanies evaluated_permission "ask".

        - `type: "always_ask"`

      - `BetaManagedAgentsAgentToolEvaluationAuto object`

        The resolved permission_policy was auto: the server judged this invocation individually.

        - `type: "auto"`

        - `evaluated_permission: BetaManagedAgentsAgentAutoEvaluatedPermission`

          The server's judgement for this invocation.

          - `BetaManagedAgentsAgentAutoEvaluatedPermissionAllow object`

            The server judged the invocation safe to execute without client approval.

            - `type: "allow"`

          - `BetaManagedAgentsAgentAutoEvaluatedPermissionAsk object`

            The server reached no judgement; the invocation is held for client approval.

            - `type: "ask"`

            - `reason_code: string`

              The judgement's grounds in registry-bound terms, for client branching and audit rather than end-user display. Open registry; currently "indeterminate" (no judgement was reached). Clients must tolerate values outside this set.

              maxLength: 64

          - `BetaManagedAgentsAgentAutoEvaluatedPermissionDeny object`

            The server judged the invocation high-risk, or reached no judgement and did not hold it for client approval (for example, because the organization is out of credits or has reached a spend limit): it is not executed, and an error tool result is appended in its place.

            - `type: "deny"`

            - `reason_code: string`

              The judgement's grounds in registry-bound terms. Open registry; currently "high_risk" (judged high-risk; the call does not run) and "indeterminate" (no judgement was reached; the call does not run). Clients must tolerate values outside this set.

              maxLength: 64

    - `session_thread_id: optional string or null`

      When set, this event was cross-posted from a subagent's thread to surface its custom tool use on the primary thread's stream. Empty on the thread's own events. Informational only: the server routes the matching `user.custom_tool_result` by `custom_tool_use_id`, so clients do not send it back.

  - `BetaManagedAgentsAgentMessageEvent object`

    An agent response event in the session conversation.

    - `type: "agent.message"`

    - `id: string`

      Unique identifier for this event.

    - `content: array of BetaManagedAgentsTextBlock or BetaManagedAgentsRedactedBlock`

      Array of text blocks comprising the agent response.

      - `BetaManagedAgentsTextBlock object`

        Regular text content.

      - `BetaManagedAgentsRedactedBlock object`

        Placeholder for content withheld by Anthropic model policy.

    - `processed_at: string`

      Timestamp when this response was generated.

      format: date-time

  - `BetaManagedAgentsAgentThinkingEvent object`

    Indicates the agent is making forward progress via extended thinking. A progress signal, not a content carrier.

    - `type: "agent.thinking"`

    - `id: string`

      Unique identifier for this event.

    - `processed_at: string`

      Timestamp when this thinking was produced.

      format: date-time

  - `BetaManagedAgentsAgentMCPToolUseEvent object`

    Event emitted when the agent invokes a tool provided by an MCP server.

    - `type: "agent.mcp_tool_use"`

    - `id: string`

      Unique identifier for this event.

    - `input: map[unknown]`

      Input parameters for the tool call.

    - `mcp_server_name: string`

      Name of the MCP server providing the tool.

    - `name: string`

      Name of the MCP tool being used.

    - `processed_at: string`

      Timestamp when this event was processed.

      format: date-time

    - `evaluated_permission: optional BetaManagedAgentsAgentEvaluatedPermission`

      The evaluated permission policy for this tool invocation.

    - `evaluation: optional BetaManagedAgentsAgentToolEvaluation`

      Which resolved permission_policy produced evaluated_permission: always_allow, always_ask, or auto (with the server's per-invocation judgement). Absent only when the server refused the call before any policy applied (for example, the named tool is not enabled in the session); such a refusal has evaluated_permission deny. An event recorded before this field existed reads as the arm its evaluated_permission implies (always_allow for allow, always_ask for ask).

    - `session_thread_id: optional string or null`

      When set, this event was cross-posted from a subagent's thread to surface its permission request on the primary thread's stream. Empty on the thread's own events. Informational only: the server routes the matching `user.tool_confirmation` by `tool_use_id`, so clients do not send it back.

  - `BetaManagedAgentsBedrockAgentMCPToolResultEvent object`

    Event representing the result of an MCP tool execution.

    - `type: "agent.mcp_tool_result"`

    - `id: string`

      Unique identifier for this event.

      pattern: ^sevt_(local_)?01[1-9A-HJ-NP-Za-km-z]{22}$

    - `content: array of BetaManagedAgentsTextBlock or BetaManagedAgentsImageBlock or BetaManagedAgentsDocumentBlock or BetaManagedAgentsSearchResultBlock`

      The result content returned by the tool.

      - `BetaManagedAgentsTextBlock object`

        Regular text content.

      - `BetaManagedAgentsImageBlock object`

        Image content specified directly as base64 data or as a reference via a URL.

      - `BetaManagedAgentsDocumentBlock object`

        Document content, either specified directly as base64 data, as text, or as a reference via a URL.

      - `BetaManagedAgentsSearchResultBlock object`

        A block containing a web search result.

    - `is_error: boolean`

      Whether the tool execution resulted in an error.

    - `mcp_tool_use_id: string`

      The id of the `agent.mcp_tool_use` event this result corresponds to.

      pattern: ^sevt_(local_)?01[1-9A-HJ-NP-Za-km-z]{22}$

    - `processed_at: string or null`

      Timestamp when this event was processed. Null while the result is queued.

      format: date-time

  - `BetaManagedAgentsAgentToolUseEvent object`

    Event emitted when the agent invokes a built-in agent tool.

    - `type: "agent.tool_use"`

    - `id: string`

      Unique identifier for this event.

    - `input: map[unknown]`

      Input parameters for the tool call.

    - `name: string`

      Name of the agent tool being used.

    - `processed_at: string`

      Timestamp when this event was processed.

      format: date-time

    - `evaluated_permission: optional BetaManagedAgentsAgentEvaluatedPermission`

      The evaluated permission policy for this tool invocation.

    - `evaluation: optional BetaManagedAgentsAgentToolEvaluation`

      Which resolved permission_policy produced evaluated_permission: always_allow, always_ask, or auto (with the server's per-invocation judgement). Absent only when the server refused the call before any policy applied (for example, the named tool is not enabled in the session); such a refusal has evaluated_permission deny. An event recorded before this field existed reads as the arm its evaluated_permission implies (always_allow for allow, always_ask for ask).

    - `session_thread_id: optional string or null`

      When set, this event was cross-posted from a subagent's thread to surface its permission request on the primary thread's stream. Empty on the thread's own events. Informational only: the server routes the matching `user.tool_confirmation` or `user.tool_result` by `tool_use_id`, so clients do not send it back.

  - `BetaManagedAgentsBedrockAgentToolResultEvent object`

    The result of a tool call that the service ran or ended itself, such as a memory tool call, or a built-in tool call that was interrupted or denied. A call that goes to the sandbox normally gets a `user.tool_result` event instead, even when the sandbox does not start or stops answering. Clients cannot send either event.

    - `type: "agent.tool_result"`

    - `id: string`

      Unique identifier for this event.

      pattern: ^sevt_(local_)?01[1-9A-HJ-NP-Za-km-z]{22}$

    - `content: array of BetaManagedAgentsTextBlock or BetaManagedAgentsImageBlock or BetaManagedAgentsDocumentBlock or BetaManagedAgentsSearchResultBlock`

      The result content returned by the tool.

      - `BetaManagedAgentsTextBlock object`

        Regular text content.

      - `BetaManagedAgentsImageBlock object`

        Image content specified directly as base64 data or as a reference via a URL.

      - `BetaManagedAgentsDocumentBlock object`

        Document content, either specified directly as base64 data, as text, or as a reference via a URL.

      - `BetaManagedAgentsSearchResultBlock object`

        A block containing a web search result.

    - `is_error: boolean`

      Whether the tool execution resulted in an error.

    - `processed_at: string or null`

      Timestamp when this event was processed. Null while the result is queued.

      format: date-time

    - `tool_use_id: string`

      The id of the `agent.tool_use` event this result corresponds to.

      pattern: ^sevt_(local_)?01[1-9A-HJ-NP-Za-km-z]{22}$

  - `BetaManagedAgentsAgentThreadMessageReceivedEvent object`

    Delivery event written to the target thread's input stream when an agent-to-agent message arrives.

    - `type: "agent.thread_message_received"`

    - `id: string`

      Unique identifier for this event.

    - `content: array of BetaManagedAgentsTextBlock or BetaManagedAgentsImageBlock or BetaManagedAgentsDocumentBlock or BetaManagedAgentsRedactedBlock`

      Message content blocks.

      - `BetaManagedAgentsTextBlock object`

        Regular text content.

      - `BetaManagedAgentsImageBlock object`

        Image content specified directly as base64 data or as a reference via a URL.

      - `BetaManagedAgentsDocumentBlock object`

        Document content, either specified directly as base64 data, as text, or as a reference via a URL.

      - `BetaManagedAgentsRedactedBlock object`

        Placeholder for content withheld by Anthropic model policy.

    - `from_session_thread_id: string`

      Public `sthr_` ID of the thread that sent the message.

    - `processed_at: string`

      Timestamp when the message was received.

      format: date-time

    - `from_agent_name: optional string or null`

      Name of the callable agent this message came from. Absent when received from the primary agent.

  - `BetaManagedAgentsAgentThreadMessageSentEvent object`

    Observability event emitted to the sender's output stream when an agent-to-agent message is sent.

    - `type: "agent.thread_message_sent"`

    - `id: string`

      Unique identifier for this event.

    - `content: array of BetaManagedAgentsTextBlock or BetaManagedAgentsImageBlock or BetaManagedAgentsDocumentBlock or BetaManagedAgentsRedactedBlock`

      Message content blocks.

      - `BetaManagedAgentsTextBlock object`

        Regular text content.

      - `BetaManagedAgentsImageBlock object`

        Image content specified directly as base64 data or as a reference via a URL.

      - `BetaManagedAgentsDocumentBlock object`

        Document content, either specified directly as base64 data, as text, or as a reference via a URL.

      - `BetaManagedAgentsRedactedBlock object`

        Placeholder for content withheld by Anthropic model policy.

    - `processed_at: string`

      Timestamp when the message was sent.

      format: date-time

    - `to_session_thread_id: string`

      Public `sthr_` ID of the thread the message was sent to.

    - `to_agent_name: optional string or null`

      Name of the callable agent this message was sent to. Absent when sent to the primary agent.

  - `BetaManagedAgentsAgentThreadContextCompactedEvent object`

    Indicates that context compaction (summarization) occurred during the session.

    - `type: "agent.thread_context_compacted"`

    - `id: string`

      Unique identifier for this event.

    - `processed_at: string`

      Timestamp when compaction was processed.

      format: date-time

  - `BetaManagedAgentsBedrockSessionErrorEvent object`

    An error event indicating a problem occurred during session execution.

    - `type: "session.error"`

    - `id: string`

      Unique identifier for this event.

      pattern: ^sevt_(local_)?01[1-9A-HJ-NP-Za-km-z]{22}$

    - `error: BetaManagedAgentsUnknownErrorObject or BetaManagedAgentsModelOverloadedErrorObject or BetaManagedAgentsModelRateLimitedErrorObject or 11 more`

      - `BetaManagedAgentsUnknownErrorObject object`

        An unknown or unexpected error occurred during session execution. A fallback variant; clients that don't recognize a new error code can match on `retry_status` and `message` alone.

        - `type: "unknown_error"`

        - `message: string`

          Human-readable error description.

        - `retry_status: BetaManagedAgentsRetryStatusRetrying or BetaManagedAgentsRetryStatusExhausted or BetaManagedAgentsRetryStatusTerminal`

          What the client should do next.

          - `BetaManagedAgentsRetryStatusRetrying object`

            The server is retrying automatically. Client should wait; the same error type may fire again as retrying, then once as exhausted when the retry budget runs out.

            - `type: "retrying"`

          - `BetaManagedAgentsRetryStatusExhausted object`

            This turn is dead and the session returns to idle. Client may send a new prompt. User messages that the agent has not yet read stay queued for a later turn. If the session has `async_tools` enabled, it can stay `running` with no time limit. The client can send a new prompt before it goes idle, which can end open tool calls. It can also go idle with `requires_action` if a tool call still waits on the client.

            - `type: "exhausted"`

          - `BetaManagedAgentsRetryStatusTerminal object`

            The session encountered a terminal error and will transition to `terminated` state.

            - `type: "terminal"`

      - `BetaManagedAgentsModelOverloadedErrorObject object`

        The model is currently overloaded. Emitted after automatic retries are exhausted.

        - `type: "model_overloaded_error"`

        - `message: string`

          Human-readable error description.

        - `retry_status: BetaManagedAgentsRetryStatusRetrying or BetaManagedAgentsRetryStatusExhausted or BetaManagedAgentsRetryStatusTerminal`

          What the client should do next.

          - `BetaManagedAgentsRetryStatusRetrying object`

            The server is retrying automatically. Client should wait; the same error type may fire again as retrying, then once as exhausted when the retry budget runs out.

          - `BetaManagedAgentsRetryStatusExhausted object`

            This turn is dead and the session returns to idle. Client may send a new prompt. User messages that the agent has not yet read stay queued for a later turn. If the session has `async_tools` enabled, it can stay `running` with no time limit. The client can send a new prompt before it goes idle, which can end open tool calls. It can also go idle with `requires_action` if a tool call still waits on the client.

          - `BetaManagedAgentsRetryStatusTerminal object`

            The session encountered a terminal error and will transition to `terminated` state.

      - `BetaManagedAgentsModelRateLimitedErrorObject object`

        The model request was rate-limited.

        - `type: "model_rate_limited_error"`

        - `message: string`

          Human-readable error description.

        - `retry_status: BetaManagedAgentsRetryStatusRetrying or BetaManagedAgentsRetryStatusExhausted or BetaManagedAgentsRetryStatusTerminal`

          What the client should do next.

          - `BetaManagedAgentsRetryStatusRetrying object`

            The server is retrying automatically. Client should wait; the same error type may fire again as retrying, then once as exhausted when the retry budget runs out.

          - `BetaManagedAgentsRetryStatusExhausted object`

            This turn is dead and the session returns to idle. Client may send a new prompt. User messages that the agent has not yet read stay queued for a later turn. If the session has `async_tools` enabled, it can stay `running` with no time limit. The client can send a new prompt before it goes idle, which can end open tool calls. It can also go idle with `requires_action` if a tool call still waits on the client.

          - `BetaManagedAgentsRetryStatusTerminal object`

            The session encountered a terminal error and will transition to `terminated` state.

      - `BetaManagedAgentsModelRequestFailedErrorObject object`

        A model request failed for a reason other than overload or rate-limiting.

        - `type: "model_request_failed_error"`

        - `message: string`

          Human-readable error description.

        - `retry_status: BetaManagedAgentsRetryStatusRetrying or BetaManagedAgentsRetryStatusExhausted or BetaManagedAgentsRetryStatusTerminal`

          What the client should do next.

          - `BetaManagedAgentsRetryStatusRetrying object`

            The server is retrying automatically. Client should wait; the same error type may fire again as retrying, then once as exhausted when the retry budget runs out.

          - `BetaManagedAgentsRetryStatusExhausted object`

            This turn is dead and the session returns to idle. Client may send a new prompt. User messages that the agent has not yet read stay queued for a later turn. If the session has `async_tools` enabled, it can stay `running` with no time limit. The client can send a new prompt before it goes idle, which can end open tool calls. It can also go idle with `requires_action` if a tool call still waits on the client.

          - `BetaManagedAgentsRetryStatusTerminal object`

            The session encountered a terminal error and will transition to `terminated` state.

      - `BetaManagedAgentsMCPConnectionFailedErrorObject object`

        Failed to connect to an MCP server.

        - `type: "mcp_connection_failed_error"`

        - `mcp_server_name: string`

          Name of the MCP server that failed to connect.

        - `message: string`

          Human-readable error description.

        - `retry_status: BetaManagedAgentsRetryStatusRetrying or BetaManagedAgentsRetryStatusExhausted or BetaManagedAgentsRetryStatusTerminal`

          What the client should do next.

          - `BetaManagedAgentsRetryStatusRetrying object`

            The server is retrying automatically. Client should wait; the same error type may fire again as retrying, then once as exhausted when the retry budget runs out.

          - `BetaManagedAgentsRetryStatusExhausted object`

            This turn is dead and the session returns to idle. Client may send a new prompt. User messages that the agent has not yet read stay queued for a later turn. If the session has `async_tools` enabled, it can stay `running` with no time limit. The client can send a new prompt before it goes idle, which can end open tool calls. It can also go idle with `requires_action` if a tool call still waits on the client.

          - `BetaManagedAgentsRetryStatusTerminal object`

            The session encountered a terminal error and will transition to `terminated` state.

      - `BetaManagedAgentsMCPAuthenticationFailedErrorObject object`

        Authentication to an MCP server failed.

        - `type: "mcp_authentication_failed_error"`

        - `mcp_server_name: string`

          Name of the MCP server that failed authentication.

        - `message: string`

          Human-readable error description.

        - `retry_status: BetaManagedAgentsRetryStatusRetrying or BetaManagedAgentsRetryStatusExhausted or BetaManagedAgentsRetryStatusTerminal`

          What the client should do next.

          - `BetaManagedAgentsRetryStatusRetrying object`

            The server is retrying automatically. Client should wait; the same error type may fire again as retrying, then once as exhausted when the retry budget runs out.

          - `BetaManagedAgentsRetryStatusExhausted object`

            This turn is dead and the session returns to idle. Client may send a new prompt. User messages that the agent has not yet read stay queued for a later turn. If the session has `async_tools` enabled, it can stay `running` with no time limit. The client can send a new prompt before it goes idle, which can end open tool calls. It can also go idle with `requires_action` if a tool call still waits on the client.

          - `BetaManagedAgentsRetryStatusTerminal object`

            The session encountered a terminal error and will transition to `terminated` state.

      - `BetaManagedAgentsToolUseLimitReachedErrorObject object`

        The turn stopped at one of two limits on tool use, not because a request failed. One limit is on tool-use rounds (one model response that calls tools, plus running those tools, is one round). The other is on model responses in a row that each request a single tool call and are cut off by the model's output or context limit before the call is complete. None of those calls runs. `message` states the limit that applied. The thread goes idle with `stop_reason: retries_exhausted` (a child thread then terminates); the next `user.message` starts a new turn. If the session has `async_tools` enabled, the thread can stay `running` first. It can also go idle with `requires_action`, without terminating, if a tool call still waits on the client.

        - `type: "tool_use_limit_reached_error"`

        - `message: string`

          Human-readable error description.

        - `retry_status: BetaManagedAgentsRetryStatusRetrying or BetaManagedAgentsRetryStatusExhausted or BetaManagedAgentsRetryStatusTerminal`

          What the client should do next.

          - `BetaManagedAgentsRetryStatusRetrying object`

            The server is retrying automatically. Client should wait; the same error type may fire again as retrying, then once as exhausted when the retry budget runs out.

          - `BetaManagedAgentsRetryStatusExhausted object`

            This turn is dead and the session returns to idle. Client may send a new prompt. User messages that the agent has not yet read stay queued for a later turn. If the session has `async_tools` enabled, it can stay `running` with no time limit. The client can send a new prompt before it goes idle, which can end open tool calls. It can also go idle with `requires_action` if a tool call still waits on the client.

          - `BetaManagedAgentsRetryStatusTerminal object`

            The session encountered a terminal error and will transition to `terminated` state.

      - `BetaManagedAgentsCompactionLimitReachedErrorObject object`

        The turn stopped because the context was compacted the maximum number of times in a row without the model producing a message or a tool call, not because a request failed. The thread goes idle with `stop_reason: retries_exhausted` (a child thread then terminates); the next `user.message` starts a new turn. If the session has `async_tools` enabled, the thread can stay `running` first. It can also go idle with `requires_action`, without terminating, if a tool call still waits on the client.

        - `type: "compaction_limit_reached_error"`

        - `message: string`

          Human-readable error description.

        - `retry_status: BetaManagedAgentsRetryStatusRetrying or BetaManagedAgentsRetryStatusExhausted or BetaManagedAgentsRetryStatusTerminal`

          What the client should do next.

          - `BetaManagedAgentsRetryStatusRetrying object`

            The server is retrying automatically. Client should wait; the same error type may fire again as retrying, then once as exhausted when the retry budget runs out.

          - `BetaManagedAgentsRetryStatusExhausted object`

            This turn is dead and the session returns to idle. Client may send a new prompt. User messages that the agent has not yet read stay queued for a later turn. If the session has `async_tools` enabled, it can stay `running` with no time limit. The client can send a new prompt before it goes idle, which can end open tool calls. It can also go idle with `requires_action` if a tool call still waits on the client.

          - `BetaManagedAgentsRetryStatusTerminal object`

            The session encountered a terminal error and will transition to `terminated` state.

      - `BetaManagedAgentsS3AccessDeniedErrorObject object`

        S3 refused the sandbox's execution role, or the bucket does not belong to the account that created the session. No tool runs in the sandbox until it starts successfully.

        - `type: "s3_access_denied_error"`

        - `message: string`

          Human-readable error description.

        - `path: string or null`

          The `mount_path` of the entry that failed. Null when it could not be identified.

        - `retry_status: BetaManagedAgentsRetryStatusRetrying or BetaManagedAgentsRetryStatusExhausted or BetaManagedAgentsRetryStatusTerminal`

          What the client should do next. Always `exhausted`. Fix the cause before trying again. This error can end a running turn with the stop reason `retries_exhausted`. To retry, send a new message, which tries the mounts and copies again. Messages the session already accepted are kept, so do not send them again. If the session is already idle, it keeps its stop reason, and no `session.status_idle` event follows.

          - `BetaManagedAgentsRetryStatusRetrying object`

            The server is retrying automatically. Client should wait; the same error type may fire again as retrying, then once as exhausted when the retry budget runs out.

          - `BetaManagedAgentsRetryStatusExhausted object`

            This turn is dead and the session returns to idle. Client may send a new prompt. User messages that the agent has not yet read stay queued for a later turn. If the session has `async_tools` enabled, it can stay `running` with no time limit. The client can send a new prompt before it goes idle, which can end open tool calls. It can also go idle with `requires_action` if a tool call still waits on the client.

          - `BetaManagedAgentsRetryStatusTerminal object`

            The session encountered a terminal error and will transition to `terminated` state.

      - `BetaManagedAgentsS3NotFoundErrorObject object`

        The bucket of a mount, or the object of a copy, does not exist. No tool runs in the sandbox until it starts successfully.

        - `type: "s3_not_found_error"`

        - `message: string`

          Human-readable error description.

        - `path: string or null`

          The `mount_path` of the entry that failed. Null when it could not be identified.

        - `retry_status: BetaManagedAgentsRetryStatusRetrying or BetaManagedAgentsRetryStatusExhausted or BetaManagedAgentsRetryStatusTerminal`

          What the client should do next. Always `exhausted`. Fix the cause before trying again. This error can end a running turn with the stop reason `retries_exhausted`. To retry, send a new message, which tries the mounts and copies again. Messages the session already accepted are kept, so do not send them again. If the session is already idle, it keeps its stop reason, and no `session.status_idle` event follows.

          - `BetaManagedAgentsRetryStatusRetrying object`

            The server is retrying automatically. Client should wait; the same error type may fire again as retrying, then once as exhausted when the retry budget runs out.

          - `BetaManagedAgentsRetryStatusExhausted object`

            This turn is dead and the session returns to idle. Client may send a new prompt. User messages that the agent has not yet read stay queued for a later turn. If the session has `async_tools` enabled, it can stay `running` with no time limit. The client can send a new prompt before it goes idle, which can end open tool calls. It can also go idle with `requires_action` if a tool call still waits on the client.

          - `BetaManagedAgentsRetryStatusTerminal object`

            The session encountered a terminal error and will transition to `terminated` state.

      - `BetaManagedAgentsS3MountErrorObject object`

        A mount failed, and no more specific error type describes the cause. It can also be sent, with a null `path`, when the sandbox is not ready in time. No tool runs in the sandbox until it starts successfully.

        - `type: "s3_mount_error"`

        - `message: string`

          Human-readable error description.

        - `path: string or null`

          The `mount_path` of the entry that failed. Null when it could not be identified.

        - `retry_status: BetaManagedAgentsRetryStatusRetrying or BetaManagedAgentsRetryStatusExhausted or BetaManagedAgentsRetryStatusTerminal`

          What the client should do next. Always `exhausted`. Fix the cause, if there is one, before trying again. This error can end a running turn with the stop reason `retries_exhausted`. To retry, send a new message, which tries the mounts and copies again. Messages the session already accepted are kept, so do not send them again. If the session is already idle, it keeps its stop reason, and no `session.status_idle` event follows. If the sandbox stopped while a tool call was running and the retry fails too, create a new session.

          - `BetaManagedAgentsRetryStatusRetrying object`

            The server is retrying automatically. Client should wait; the same error type may fire again as retrying, then once as exhausted when the retry budget runs out.

          - `BetaManagedAgentsRetryStatusExhausted object`

            This turn is dead and the session returns to idle. Client may send a new prompt. User messages that the agent has not yet read stay queued for a later turn. If the session has `async_tools` enabled, it can stay `running` with no time limit. The client can send a new prompt before it goes idle, which can end open tool calls. It can also go idle with `requires_action` if a tool call still waits on the client.

          - `BetaManagedAgentsRetryStatusTerminal object`

            The session encountered a terminal error and will transition to `terminated` state.

      - `BetaManagedAgentsS3CopyErrorObject object`

        A copy failed, and no more specific error type describes the cause. An object over the `s3_object` size limits is one such cause. No tool runs in the sandbox until it starts successfully.

        - `type: "s3_copy_error"`

        - `message: string`

          Human-readable error description.

        - `path: string or null`

          The `mount_path` of the entry that failed. Null when it could not be identified.

        - `retry_status: BetaManagedAgentsRetryStatusRetrying or BetaManagedAgentsRetryStatusExhausted or BetaManagedAgentsRetryStatusTerminal`

          What the client should do next. Always `exhausted`. Fix the cause before trying again. This error can end a running turn with the stop reason `retries_exhausted`. To retry, send a new message, which tries the mounts and copies again. Messages the session already accepted are kept, so do not send them again. If the session is already idle, it keeps its stop reason, and no `session.status_idle` event follows.

          - `BetaManagedAgentsRetryStatusRetrying object`

            The server is retrying automatically. Client should wait; the same error type may fire again as retrying, then once as exhausted when the retry budget runs out.

          - `BetaManagedAgentsRetryStatusExhausted object`

            This turn is dead and the session returns to idle. Client may send a new prompt. User messages that the agent has not yet read stay queued for a later turn. If the session has `async_tools` enabled, it can stay `running` with no time limit. The client can send a new prompt before it goes idle, which can end open tool calls. It can also go idle with `requires_action` if a tool call still waits on the client.

          - `BetaManagedAgentsRetryStatusTerminal object`

            The session encountered a terminal error and will transition to `terminated` state.

      - `BetaManagedAgentsMountPathConflictErrorObject object`

        The `mount_path` of an `s3_mount` or `s3_object` is at, above, or under a mount the sandbox already holds. An `s3_object` under storage kept for this session alone, such as AgentCore session storage, is not a conflict. A retry cannot clear the conflict: create a new session with another path, or change the sandbox.

        - `type: "mount_path_conflict_error"`

        - `message: string`

          Human-readable error description.

        - `path: string or null`

          The `mount_path` of the entry that failed. Null when it could not be identified.

        - `retry_status: BetaManagedAgentsRetryStatusRetrying or BetaManagedAgentsRetryStatusExhausted or BetaManagedAgentsRetryStatusTerminal`

          What the client should do next. Always `exhausted`. Create a new session with another path, or change the sandbox. This error can end a running turn with the stop reason `retries_exhausted`. If the session is already idle, it keeps its stop reason, and no `session.status_idle` event follows.

          - `BetaManagedAgentsRetryStatusRetrying object`

            The server is retrying automatically. Client should wait; the same error type may fire again as retrying, then once as exhausted when the retry budget runs out.

          - `BetaManagedAgentsRetryStatusExhausted object`

            This turn is dead and the session returns to idle. Client may send a new prompt. User messages that the agent has not yet read stay queued for a later turn. If the session has `async_tools` enabled, it can stay `running` with no time limit. The client can send a new prompt before it goes idle, which can end open tool calls. It can also go idle with `requires_action` if a tool call still waits on the client.

          - `BetaManagedAgentsRetryStatusTerminal object`

            The session encountered a terminal error and will transition to `terminated` state.

      - `BetaManagedAgentsWorkingDirectoryErrorObject object`

        `working_directory` does not exist, and the user the session's tools run as may not create it. A retry cannot clear it: create a new session with another path, or change the sandbox.

        - `type: "working_directory_error"`

        - `message: string`

          Human-readable error description.

        - `path: string or null`

          The session's `working_directory`. Null when it could not be identified.

        - `retry_status: BetaManagedAgentsRetryStatusRetrying or BetaManagedAgentsRetryStatusExhausted or BetaManagedAgentsRetryStatusTerminal`

          What the client should do next. Always `exhausted`. Create a new session with another path, or change the sandbox. This error can end a running turn with the stop reason `retries_exhausted`. If the session is already idle, it keeps its stop reason, and no `session.status_idle` event follows.

          - `BetaManagedAgentsRetryStatusRetrying object`

            The server is retrying automatically. Client should wait; the same error type may fire again as retrying, then once as exhausted when the retry budget runs out.

          - `BetaManagedAgentsRetryStatusExhausted object`

            This turn is dead and the session returns to idle. Client may send a new prompt. User messages that the agent has not yet read stay queued for a later turn. If the session has `async_tools` enabled, it can stay `running` with no time limit. The client can send a new prompt before it goes idle, which can end open tool calls. It can also go idle with `requires_action` if a tool call still waits on the client.

          - `BetaManagedAgentsRetryStatusTerminal object`

            The session encountered a terminal error and will transition to `terminated` state.

    - `processed_at: string`

      Timestamp when the error occurred.

      format: date-time

  - `BetaManagedAgentsSessionStatusRescheduledEvent object`

    Indicates the session is recovering from an error state and is rescheduled for execution.

    - `type: "session.status_rescheduled"`

    - `id: string`

      Unique identifier for this event.

    - `processed_at: string`

      Timestamp of status change.

      format: date-time

  - `BetaManagedAgentsSessionStatusRunningEvent object`

    Indicates the session is actively running and the agent is working.

    - `type: "session.status_running"`

    - `id: string`

      Unique identifier for this event.

    - `processed_at: string`

      Timestamp of status change.

      format: date-time

  - `BetaManagedAgentsSessionStatusIdleEvent object`

    Indicates the agent has paused and is awaiting user input.

    - `type: "session.status_idle"`

    - `id: string`

      Unique identifier for this event.

    - `processed_at: string`

      Timestamp of status change.

      format: date-time

    - `stop_details: BetaManagedAgentsSessionRefusalStopDetails or null`

      Structured information about why the session stopped. `null` when there is nothing more to report.

      - `type: "refusal"`

      - `category: "cyber" or "bio" or "frontier_llm" or 3 more or null`

        The policy category that triggered the refusal, or `null` when there is no named category. New values can be added over time.

        - `"cyber"`

        - `"bio"`

        - `"frontier_llm"`

        - `"reasoning_extraction"`

        - `"general_harms"`

        - `"cryptanalysis"`

      - `explanation: string or null`

        Human-readable explanation of the refusal, or `null` when none is available. The wording can change, so do not parse it.

    - `stop_reason: BetaManagedAgentsSessionEndTurn or BetaManagedAgentsSessionRequiresAction or BetaManagedAgentsSessionRetriesExhausted or 2 more`

      - `BetaManagedAgentsSessionEndTurn object`

        The agent completed its turn naturally and is ready for the next user message.

        - `type: "end_turn"`

      - `BetaManagedAgentsSessionRequiresAction object`

        The agent is idle waiting on one or more blocking user-input events (tool confirmation, custom tool result, etc.). Resolving all of them transitions the session back to running. If the session has `async_tools` enabled, it can also go back to running after some of them are resolved, after an accepted `user.message`, or with no input from the client.

        - `type: "requires_action"`

        - `event_ids: array of string`

          The ids of events the agent is blocked on. Resolving fewer than all re-emits `session.status_idle` with the remainder. If the session has `async_tools` enabled, it can go to `running` first, and the next idle event can list other ids. Several idle events can list the same id, so execute each call only once.

      - `BetaManagedAgentsSessionRetriesExhausted object`

        The turn ended because repeated errors exhausted the retry budget or an error escalated to `retry_status: 'exhausted'`.

        - `type: "retries_exhausted"`

      - `BetaManagedAgentsSessionBudgetReached object`

        The agent stopped because the session's tracked list cost reached its budget, or because its usage includes a model with no list price (which the budget cannot measure). Raise the budget to continue — or, if raising is rejected because a model has no list price, remove the budget.

        - `type: "budget_reached"`

      - `BetaManagedAgentsSessionRefusal object`

        The turn ended because the model's response was refused, for example by a safety classifier.

        - `type: "refusal"`

  - `BetaManagedAgentsSessionStatusTerminatedEvent object`

    Indicates the session has terminated, either due to an error or completion.

    - `type: "session.status_terminated"`

    - `id: string`

      Unique identifier for this event.

    - `processed_at: string`

      Timestamp of status change.

      format: date-time

  - `BetaManagedAgentsSessionThreadCreatedEvent object`

    Emitted when a child thread is created. Written to the parent thread's output stream so clients observing the session see child creation.

    - `type: "session.thread_created"`

    - `id: string`

      Unique identifier for this event.

    - `agent_name: string`

      Name of the callable agent the thread runs.

    - `processed_at: string`

      Timestamp when the thread was created.

      format: date-time

    - `session_thread_id: string`

      Public `sthr_` ID of the newly created thread.

    - `workflow_run_id: string or null`

      Identifier of the workflow run that created the thread, or `null` for any other thread.

  - `BetaManagedAgentsSessionThreadStatusRunningEvent object`

    A session thread has begun executing. Emitted on the thread's own stream and cross-posted to the primary stream for child threads.

    - `type: "session.thread_status_running"`

    - `id: string`

      Unique identifier for this event.

    - `agent_name: string`

      Name of the agent the thread runs.

    - `processed_at: string`

      Timestamp of the status transition.

      format: date-time

    - `session_thread_id: string`

      Public sthr_ ID of the thread that started running.

  - `BetaManagedAgentsSessionThreadStatusIdleEvent object`

    A session thread has yielded and is awaiting input. Emitted on the thread's own stream and cross-posted to the primary stream for child threads.

    - `type: "session.thread_status_idle"`

    - `id: string`

      Unique identifier for this event.

    - `agent_name: string`

      Name of the agent the thread runs.

    - `processed_at: string`

      Timestamp of the status transition.

      format: date-time

    - `session_thread_id: string`

      Public sthr_ ID of the thread that went idle.

    - `stop_details: BetaManagedAgentsSessionRefusalStopDetails or null`

      Structured information about why the thread stopped. `null` when there is nothing more to report.

    - `stop_reason: BetaManagedAgentsSessionEndTurn or BetaManagedAgentsSessionRequiresAction or BetaManagedAgentsSessionRetriesExhausted or 2 more`

      - `BetaManagedAgentsSessionEndTurn object`

        The agent completed its turn naturally and is ready for the next user message.

      - `BetaManagedAgentsSessionRequiresAction object`

        The agent is idle waiting on one or more blocking user-input events (tool confirmation, custom tool result, etc.). Resolving all of them transitions the session back to running. If the session has `async_tools` enabled, it can also go back to running after some of them are resolved, after an accepted `user.message`, or with no input from the client.

      - `BetaManagedAgentsSessionRetriesExhausted object`

        The turn ended because repeated errors exhausted the retry budget or an error escalated to `retry_status: 'exhausted'`.

      - `BetaManagedAgentsSessionBudgetReached object`

        The agent stopped because the session's tracked list cost reached its budget, or because its usage includes a model with no list price (which the budget cannot measure). Raise the budget to continue — or, if raising is rejected because a model has no list price, remove the budget.

      - `BetaManagedAgentsSessionRefusal object`

        The turn ended because the model's response was refused, for example by a safety classifier.

  - `BetaManagedAgentsSessionThreadStatusTerminatedEvent object`

    A session thread has terminated and will accept no further input. Emitted on the thread's own stream and cross-posted to the primary stream for child threads.

    - `type: "session.thread_status_terminated"`

    - `id: string`

      Unique identifier for this event.

    - `agent_name: string`

      Name of the agent the thread runs.

    - `processed_at: string`

      Timestamp of the status transition.

      format: date-time

    - `session_thread_id: string`

      Public sthr_ ID of the thread that terminated.

  - `BetaManagedAgentsSessionThreadStatusRescheduledEvent object`

    A session thread hit a transient error and is retrying automatically. Emitted on the thread's own stream and cross-posted to the primary stream for child threads.

    - `type: "session.thread_status_rescheduled"`

    - `id: string`

      Unique identifier for this event.

    - `agent_name: string`

      Name of the agent the thread runs.

    - `processed_at: string`

      Timestamp of the status transition.

      format: date-time

    - `session_thread_id: string`

      Public sthr_ ID of the thread that is retrying.

  - `BetaManagedAgentsBedrockSessionUpdatedEvent object`

    Emitted when a session update changed at least one field. The new configuration applies from the next turn.

    - `type: "session.updated"`

    - `id: string`

      Unique identifier for this event.

      pattern: ^sevt_(local_)?01[1-9A-HJ-NP-Za-km-z]{22}$

    - `processed_at: string`

      Timestamp when the update was applied.

      format: date-time

    - `sent_by: BetaManagedAgentsCallerIdentity or null`

      The caller that made the update. Null when none was recorded.

    - `agent: optional BetaManagedAgentsBedrockSessionAgent`

      The session's effective agent configuration after the update. Present only when the update changed `agent` (tools or mcp_servers); when present it is the full materialised snapshot, not a diff.

      - `type: "agent"`

      - `id: string`

        Unique identifier of the agent.

      - `description: string or null`

        Description of what the agent does. Null if unset.

      - `mcp_servers: array of BetaManagedAgentsGatewayMCPServer`

        MCP servers the agent connects to.

        - `BetaManagedAgentsAWSAgentCoreGatewayMCPServer object`

          MCP server connection through an Amazon Bedrock AgentCore gateway as returned in API responses.

          - `type: "aws_agentcore_gateway"`

          - `gateway_arn: string`

            ARN of the gateway.

          - `name: string`

            Unique name of this server, referenced by mcp_toolset configurations.

      - `model: BetaManagedAgentsModelConfig`

        Model the agent uses.

        - `id: BetaManagedAgentsModel`

          The model that will power your agent.

          See [models](https://docs.anthropic.com/en/docs/models-overview) for additional details and options.

          - `"claude-opus-5-6"`

            Powerful intelligence for coding, knowledge work, and long-running agents

          - `"claude-sonnet-5-6"`

            Efficient model for coding and agents

          - `"claude-fable-5-2"`

            Built for the most ambitious work in coding, enterprise workflows, and the sciences

          - `"claude-haiku-5-5"`

            Fastest model for high-volume, real-time tasks

          - `"claude-sonnet-5-5"`

            Efficient model for coding and agents

          - `"claude-opus-5-5"`

            Powerful intelligence for coding, knowledge work, and long-running agents

          - `"claude-fable-5-1"`

            Frontier intelligence for ambitious tasks across coding, scientific discovery, and enterprise workflows

          - `"claude-sonnet-5"`

            Efficient model for coding and agents

          - `"claude-fable-5"`

            Next generation of intelligence for the hardest knowledge work and coding problems

          - `"claude-opus-5"`

            Powerful intelligence for long-running agents and coding

          - `"claude-opus-4-8"`

            Powerful intelligence for long-running agents and coding

          - `"claude-opus-4-7"`

            Powerful intelligence for long-running agents and coding

          - `"claude-opus-4-6"`

            Powerful intelligence for long-running agents and coding

          - `"claude-sonnet-4-6"`

            Best combination of speed and intelligence

          - `"claude-haiku-4-5"`

          - `"claude-haiku-4-5-20251001"`

          - `"claude-opus-4-5"`

            **Deprecated**: Will reach end-of-life on January 22, 2027. Please migrate to claude-opus-5-5. Visit https://docs.anthropic.com/en/docs/resources/model-deprecations for more information.

            Powerful intelligence for long-running agents and coding

          - `"claude-opus-4-5-20251101"`

            **Deprecated**: Will reach end-of-life on January 22, 2027. Please migrate to claude-opus-5-5. Visit https://docs.anthropic.com/en/docs/resources/model-deprecations for more information.

            Powerful intelligence for long-running agents and coding

          - `string`

        - `effort: optional BetaManagedAgentsEffortLow or BetaManagedAgentsEffortMedium or BetaManagedAgentsEffortHigh or 2 more`

          How hard Claude works on each inference call. One of `low`, `medium`, `high`, `xhigh`, `max`. Always present; resolved to the per-model default at save time when not supplied.

          - `BetaManagedAgentsEffortLow object`

            Low effort. Favors latency over reasoning depth.

            - `type: "low"`

          - `BetaManagedAgentsEffortMedium object`

            Medium effort. Balances latency and reasoning depth.

            - `type: "medium"`

          - `BetaManagedAgentsEffortHigh object`

            High effort. Favors reasoning depth.

            - `type: "high"`

          - `BetaManagedAgentsEffortXHigh object`

            Extra-high effort. Not all models accept this level.

            - `type: "xhigh"`

          - `BetaManagedAgentsEffortMax object`

            Maximum effort. Favors reasoning depth over latency.

            - `type: "max"`

        - `inference_geo: optional string`

          Geographic region for model inference. When unset, requests fall through to the workspace's default_inference_geo.

        - `speed: optional "standard" or "fast"`

          Inference speed mode. `fast` provides significantly faster output token generation at premium pricing. Defaults to `standard`. Not all models support `fast`; invalid combinations are rejected at create time.

          - `"standard"`

          - `"fast"`

      - `multiagent: BetaManagedAgentsBedrockSessionMultiagent or null`

        Resolved multiagent orchestration configuration. Null when the agent is single-threaded.

        - `BetaManagedAgentsBedrockSessionMultiagentCoordinator object`

          Resolved coordinator topology with full agent definitions for each roster member.

          - `type: "coordinator"`

          - `agents: array of BetaManagedAgentsBedrockSessionRosterEntry`

            Full `agent` definitions the coordinator may spawn as session threads.

            - `BetaManagedAgentsBedrockSessionThreadAgent object`

              Resolved `agent` definition for a single `session_thread` on Amazon Bedrock. Snapshot of the agent at thread creation time. The multiagent roster is not repeated here; read it from the session's `agent`.

              - `type: "agent"`

              - `id: string`

                Unique identifier of the agent.

              - `description: string or null`

                Description of what the agent does. Null if unset.

              - `mcp_servers: array of BetaManagedAgentsGatewayMCPServer`

                MCP servers the agent connects to.

                - `BetaManagedAgentsAWSAgentCoreGatewayMCPServer object`

                  MCP server connection through an Amazon Bedrock AgentCore gateway as returned in API responses.

              - `model: BetaManagedAgentsModelConfig`

                Model the agent uses.

              - `name: string`

                Human-readable name of the agent.

              - `skills: array of BetaManagedAgentsSandboxSkill`

                Folders of skills available to the agent, with `{session_id}` filled in.

                - `BetaManagedAgentsSandboxPathSkill object`

                  A folder in the session's sandbox that contains skills, as returned in API responses.

                  - `type: "sandbox_path"`

                  - `path: string`

                    Absolute path of the folder.

                - `BetaManagedAgentsS3MountSkill object`

                  An S3 folder that contains skills, as returned in API responses.

                  - `type: "s3_mount"`

                  - `mount_path: string`

                    Where the folder is mounted in the sandbox.

                  - `region: string`

                    AWS Region of the bucket.

                  - `s3_uri: string`

                    The S3 folder, with exactly one trailing `/`. `{session_id}` is returned as written.

              - `system: string or null`

                System prompt. Null if unset.

              - `tools: array of BetaManagedAgentsBedrockAgentTool`

                Tool configurations available to the agent.

                - `BetaManagedAgentsAgentToolset20260401 object`

                  - `type: "agent_toolset_20260401"`

                  - `configs: array of BetaManagedAgentsAgentToolConfig`

                    - `BetaManagedAgentsBashToolConfig object`

                      Configuration for the bash tool.

                      - `type: "bash"`

                      - `enabled: boolean`

                      - `name: "bash"`

                      - `permission_policy: BetaManagedAgentsAlwaysAllowPolicy or BetaManagedAgentsAlwaysAskPolicy or BetaManagedAgentsAutoPolicy`

                        Permission policy for tool execution.

                        - `BetaManagedAgentsAlwaysAllowPolicy object`

                          Tool calls are automatically approved without user confirmation.

                          - `type: "always_allow"`

                        - `BetaManagedAgentsAlwaysAskPolicy object`

                          Tool calls require user confirmation before execution.

                          - `type: "always_ask"`

                        - `BetaManagedAgentsAutoPolicy object`

                          The server decides each tool call individually: it judges, from the tool, its input, and the session content so far, whether the call is safe to execute or high-risk, and evaluates it to allow when judged safe and to deny when judged high-risk. A call the server cannot reach a judgement on evaluates to ask, or for some causes to deny, for example when the organization is out of credits or has reached a spend limit.

                          - `type: "auto"`

                    - `BetaManagedAgentsEditToolConfig object`

                      Configuration for the edit tool.

                      - `type: "edit"`

                      - `enabled: boolean`

                      - `name: "edit"`

                      - `permission_policy: BetaManagedAgentsAlwaysAllowPolicy or BetaManagedAgentsAlwaysAskPolicy or BetaManagedAgentsAutoPolicy`

                        Permission policy for tool execution.

                        - `BetaManagedAgentsAlwaysAllowPolicy object`

                          Tool calls are automatically approved without user confirmation.

                        - `BetaManagedAgentsAlwaysAskPolicy object`

                          Tool calls require user confirmation before execution.

                        - `BetaManagedAgentsAutoPolicy object`

                          The server decides each tool call individually: it judges, from the tool, its input, and the session content so far, whether the call is safe to execute or high-risk, and evaluates it to allow when judged safe and to deny when judged high-risk. A call the server cannot reach a judgement on evaluates to ask, or for some causes to deny, for example when the organization is out of credits or has reached a spend limit.

                    - `BetaManagedAgentsReadToolConfig object`

                      Configuration for the read tool.

                      - `type: "read"`

                      - `enabled: boolean`

                      - `name: "read"`

                      - `permission_policy: BetaManagedAgentsAlwaysAllowPolicy or BetaManagedAgentsAlwaysAskPolicy or BetaManagedAgentsAutoPolicy`

                        Permission policy for tool execution.

                        - `BetaManagedAgentsAlwaysAllowPolicy object`

                          Tool calls are automatically approved without user confirmation.

                        - `BetaManagedAgentsAlwaysAskPolicy object`

                          Tool calls require user confirmation before execution.

                        - `BetaManagedAgentsAutoPolicy object`

                          The server decides each tool call individually: it judges, from the tool, its input, and the session content so far, whether the call is safe to execute or high-risk, and evaluates it to allow when judged safe and to deny when judged high-risk. A call the server cannot reach a judgement on evaluates to ask, or for some causes to deny, for example when the organization is out of credits or has reached a spend limit.

                    - `BetaManagedAgentsWriteToolConfig object`

                      Configuration for the write tool.

                      - `type: "write"`

                      - `enabled: boolean`

                      - `name: "write"`

                      - `permission_policy: BetaManagedAgentsAlwaysAllowPolicy or BetaManagedAgentsAlwaysAskPolicy or BetaManagedAgentsAutoPolicy`

                        Permission policy for tool execution.

                        - `BetaManagedAgentsAlwaysAllowPolicy object`

                          Tool calls are automatically approved without user confirmation.

                        - `BetaManagedAgentsAlwaysAskPolicy object`

                          Tool calls require user confirmation before execution.

                        - `BetaManagedAgentsAutoPolicy object`

                          The server decides each tool call individually: it judges, from the tool, its input, and the session content so far, whether the call is safe to execute or high-risk, and evaluates it to allow when judged safe and to deny when judged high-risk. A call the server cannot reach a judgement on evaluates to ask, or for some causes to deny, for example when the organization is out of credits or has reached a spend limit.

                    - `BetaManagedAgentsGlobToolConfig object`

                      Configuration for the glob tool.

                      - `type: "glob"`

                      - `enabled: boolean`

                      - `name: "glob"`

                      - `permission_policy: BetaManagedAgentsAlwaysAllowPolicy or BetaManagedAgentsAlwaysAskPolicy or BetaManagedAgentsAutoPolicy`

                        Permission policy for tool execution.

                        - `BetaManagedAgentsAlwaysAllowPolicy object`

                          Tool calls are automatically approved without user confirmation.

                        - `BetaManagedAgentsAlwaysAskPolicy object`

                          Tool calls require user confirmation before execution.

                        - `BetaManagedAgentsAutoPolicy object`

                          The server decides each tool call individually: it judges, from the tool, its input, and the session content so far, whether the call is safe to execute or high-risk, and evaluates it to allow when judged safe and to deny when judged high-risk. A call the server cannot reach a judgement on evaluates to ask, or for some causes to deny, for example when the organization is out of credits or has reached a spend limit.

                    - `BetaManagedAgentsGrepToolConfig object`

                      Configuration for the grep tool.

                      - `type: "grep"`

                      - `enabled: boolean`

                      - `name: "grep"`

                      - `permission_policy: BetaManagedAgentsAlwaysAllowPolicy or BetaManagedAgentsAlwaysAskPolicy or BetaManagedAgentsAutoPolicy`

                        Permission policy for tool execution.

                        - `BetaManagedAgentsAlwaysAllowPolicy object`

                          Tool calls are automatically approved without user confirmation.

                        - `BetaManagedAgentsAlwaysAskPolicy object`

                          Tool calls require user confirmation before execution.

                        - `BetaManagedAgentsAutoPolicy object`

                          The server decides each tool call individually: it judges, from the tool, its input, and the session content so far, whether the call is safe to execute or high-risk, and evaluates it to allow when judged safe and to deny when judged high-risk. A call the server cannot reach a judgement on evaluates to ask, or for some causes to deny, for example when the organization is out of credits or has reached a spend limit.

                    - `BetaManagedAgentsWebFetchToolConfig object`

                      Configuration for the web_fetch tool.

                      - `type: "web_fetch"`

                      - `enabled: boolean`

                      - `name: "web_fetch"`

                      - `permission_policy: BetaManagedAgentsAlwaysAllowPolicy or BetaManagedAgentsAlwaysAskPolicy or BetaManagedAgentsAutoPolicy`

                        Permission policy for tool execution.

                        - `BetaManagedAgentsAlwaysAllowPolicy object`

                          Tool calls are automatically approved without user confirmation.

                        - `BetaManagedAgentsAlwaysAskPolicy object`

                          Tool calls require user confirmation before execution.

                        - `BetaManagedAgentsAutoPolicy object`

                          The server decides each tool call individually: it judges, from the tool, its input, and the session content so far, whether the call is safe to execute or high-risk, and evaluates it to allow when judged safe and to deny when judged high-risk. A call the server cannot reach a judgement on evaluates to ask, or for some causes to deny, for example when the organization is out of credits or has reached a spend limit.

                      - `url_sources: BetaManagedAgentsWebFetchURLSources or null`

                        Which sources contribute URLs the tool may fetch, always in the object form. Null when not set, which allows every source.

                        - `client_tool_results: BetaManagedAgentsWebFetchURLSourceToolFilter or null`

                          Which custom tools' results contribute URLs that may be fetched. Null when not set, which allows every custom tool's results.

                          - `BetaManagedAgentsWebFetchURLSourceAll object`

                            Every URL from this source may be fetched. This is the default.

                            - `type: "all"`

                          - `BetaManagedAgentsWebFetchURLSourceNone object`

                            This source contributes no URLs that may be fetched.

                            - `type: "none"`

                          - `BetaManagedAgentsWebFetchURLSourceOnly object`

                            Only the named tools' results contribute URLs that may be fetched.

                            - `type: "only"`

                            - `tools: array of BetaManagedAgentsWebFetchURLSourceToolReference`

                              The tools whose results contribute. Between 1 and 128 entries, each with a different name. An empty list is rejected; use "none" to allow no tool's results.

                              - `type: "tool_reference"`

                                Must be "tool_reference".

                              - `name: string`

                                Name of the tool. Compared exactly, so upper and lower case letters are different.

                                minLength: 1, maxLength: 128

                          - `BetaManagedAgentsWebFetchURLSourceExcept object`

                            Every tool's results contribute URLs that may be fetched, except the named tools' results.

                            - `type: "except"`

                            - `tools: array of BetaManagedAgentsWebFetchURLSourceToolReference`

                              The tools whose results do not contribute. Between 1 and 128 entries, each with a different name. An empty list is rejected; use "all" to leave out no tool's results.

                              - `type: "tool_reference"`

                                Must be "tool_reference".

                              - `name: string`

                                Name of the tool. Compared exactly, so upper and lower case letters are different.

                                minLength: 1, maxLength: 128

                        - `server_tool_results: BetaManagedAgentsWebFetchURLSourceToolFilter or null`

                          Which of the web_search and web_fetch tools' results contribute URLs that may be fetched. Null when not set, which allows both.

                        - `user_input: BetaManagedAgentsWebFetchURLSourceUserInput or null`

                          Whether URLs in the text of user messages may be fetched. Null when not set, which allows them.

                          - `BetaManagedAgentsWebFetchURLSourceAll object`

                            Every URL from this source may be fetched. This is the default.

                          - `BetaManagedAgentsWebFetchURLSourceNone object`

                            This source contributes no URLs that may be fetched.

                      - `allowed_domains: optional array of string`

                      - `blocked_domains: optional array of string`

                      - `max_content_tokens: optional number or null`

                        format: int32

                    - `BetaManagedAgentsWebSearchToolConfig object`

                      Configuration for the web_search tool.

                      - `type: "web_search"`

                      - `enabled: boolean`

                      - `name: "web_search"`

                      - `permission_policy: BetaManagedAgentsAlwaysAllowPolicy or BetaManagedAgentsAlwaysAskPolicy or BetaManagedAgentsAutoPolicy`

                        Permission policy for tool execution.

                        - `BetaManagedAgentsAlwaysAllowPolicy object`

                          Tool calls are automatically approved without user confirmation.

                        - `BetaManagedAgentsAlwaysAskPolicy object`

                          Tool calls require user confirmation before execution.

                        - `BetaManagedAgentsAutoPolicy object`

                          The server decides each tool call individually: it judges, from the tool, its input, and the session content so far, whether the call is safe to execute or high-risk, and evaluates it to allow when judged safe and to deny when judged high-risk. A call the server cannot reach a judgement on evaluates to ask, or for some causes to deny, for example when the organization is out of credits or has reached a spend limit.

                      - `allowed_domains: optional array of string`

                      - `blocked_domains: optional array of string`

                      - `user_location: optional BetaManagedAgentsUserLocation or null`

                        Approximate user location for search result localization.

                        - `type: "approximate"`

                          Location precision. Only "approximate" is supported.

                        - `city: optional string or null`

                          City name.

                          minLength: 1, maxLength: 255

                        - `country: optional string or null`

                          Two-letter ISO 3166-1 country code, uppercase.

                          pattern: ^[A-Z]{2}$

                        - `region: optional string or null`

                          Region or state name.

                          minLength: 1, maxLength: 255

                        - `timezone: optional string or null`

                          IANA timezone identifier, e.g. "America/Los_Angeles".

                          minLength: 1, maxLength: 255

                  - `default_config: BetaManagedAgentsAgentToolsetDefaultConfig`

                    Resolved default configuration for agent tools.

                    - `enabled: boolean`

                    - `permission_policy: BetaManagedAgentsAlwaysAllowPolicy or BetaManagedAgentsAlwaysAskPolicy or BetaManagedAgentsAutoPolicy`

                      Permission policy for tool execution.

                      - `BetaManagedAgentsAlwaysAllowPolicy object`

                        Tool calls are automatically approved without user confirmation.

                      - `BetaManagedAgentsAlwaysAskPolicy object`

                        Tool calls require user confirmation before execution.

                      - `BetaManagedAgentsAutoPolicy object`

                        The server decides each tool call individually: it judges, from the tool, its input, and the session content so far, whether the call is safe to execute or high-risk, and evaluates it to allow when judged safe and to deny when judged high-risk. A call the server cannot reach a judgement on evaluates to ask, or for some causes to deny, for example when the organization is out of credits or has reached a spend limit.

                - `BetaManagedAgentsMCPToolset object`

                  - `type: "mcp_toolset"`

                  - `configs: array of BetaManagedAgentsMCPToolConfig`

                    - `enabled: boolean`

                    - `name: string`

                    - `permission_policy: BetaManagedAgentsAlwaysAllowPolicy or BetaManagedAgentsAlwaysAskPolicy or BetaManagedAgentsAutoPolicy`

                      Permission policy for tool execution.

                      - `BetaManagedAgentsAlwaysAllowPolicy object`

                        Tool calls are automatically approved without user confirmation.

                      - `BetaManagedAgentsAlwaysAskPolicy object`

                        Tool calls require user confirmation before execution.

                      - `BetaManagedAgentsAutoPolicy object`

                        The server decides each tool call individually: it judges, from the tool, its input, and the session content so far, whether the call is safe to execute or high-risk, and evaluates it to allow when judged safe and to deny when judged high-risk. A call the server cannot reach a judgement on evaluates to ask, or for some causes to deny, for example when the organization is out of credits or has reached a spend limit.

                  - `default_config: BetaManagedAgentsMCPToolsetDefaultConfig`

                    Resolved default configuration for all tools from an MCP server.

                    - `enabled: boolean`

                    - `permission_policy: BetaManagedAgentsAlwaysAllowPolicy or BetaManagedAgentsAlwaysAskPolicy or BetaManagedAgentsAutoPolicy`

                      Permission policy for tool execution.

                      - `BetaManagedAgentsAlwaysAllowPolicy object`

                        Tool calls are automatically approved without user confirmation.

                      - `BetaManagedAgentsAlwaysAskPolicy object`

                        Tool calls require user confirmation before execution.

                      - `BetaManagedAgentsAutoPolicy object`

                        The server decides each tool call individually: it judges, from the tool, its input, and the session content so far, whether the call is safe to execute or high-risk, and evaluates it to allow when judged safe and to deny when judged high-risk. A call the server cannot reach a judgement on evaluates to ask, or for some causes to deny, for example when the organization is out of credits or has reached a spend limit.

                  - `mcp_server_name: string`

                - `BetaManagedAgentsCustomTool object`

                  A custom tool as returned in API responses.

                  - `type: "custom"`

                  - `description: string`

                  - `input_schema: BetaManagedAgentsCustomToolInputSchema`

                    JSON Schema for custom tool input parameters.

                    - `type: "object"`

                    - `properties: optional map[unknown] or null`

                    - `required: optional array of string or null`

                  - `name: string`

                  - `permission_policy: optional BetaManagedAgentsAlwaysAllowPolicy or BetaManagedAgentsAlwaysAskPolicy or BetaManagedAgentsAutoPolicy`

                    Permission policy for this tool. Can be absent when none was set, which means always_allow.

                    - `BetaManagedAgentsAlwaysAllowPolicy object`

                      Tool calls are automatically approved without user confirmation.

                    - `BetaManagedAgentsAlwaysAskPolicy object`

                      Tool calls require user confirmation before execution.

                    - `BetaManagedAgentsAutoPolicy object`

                      The server decides each tool call individually: it judges, from the tool, its input, and the session content so far, whether the call is safe to execute or high-risk, and evaluates it to allow when judged safe and to deny when judged high-risk. A call the server cannot reach a judgement on evaluates to ask, or for some causes to deny, for example when the organization is out of credits or has reached a spend limit.

                - `BetaManagedAgentsMemoryToolset20261030 object`

                  The memory toolset of an agent, with every default filled in.

                  - `type: "memory_toolset_20261030"`

                  - `configs: array of BetaManagedAgentsMemoryToolConfig`

                    The entries the request sent, in its order. Empty if it sent none.

                    - `type: BetaManagedAgentsMemoryToolName`

                      The same value as `name`.

                      - `"memory_list"`

                      - `"memory_read"`

                      - `"memory_search"`

                      - `"memory_write"`

                      - `"memory_str_replace"`

                      - `"memory_append"`

                      - `"memory_delete"`

                    - `enabled: boolean`

                    - `name: BetaManagedAgentsMemoryToolName`

                      Memory tool identifier. `memory_list`, `memory_read` and `memory_search` read. `memory_write`, `memory_str_replace`, `memory_append` and `memory_delete` write.

                    - `permission_policy: BetaManagedAgentsAlwaysAllowPolicy or BetaManagedAgentsAlwaysAskPolicy or BetaManagedAgentsAutoPolicy`

                      Permission policy for tool execution.

                      - `BetaManagedAgentsAlwaysAllowPolicy object`

                        Tool calls are automatically approved without user confirmation.

                      - `BetaManagedAgentsAlwaysAskPolicy object`

                        Tool calls require user confirmation before execution.

                      - `BetaManagedAgentsAutoPolicy object`

                        The server decides each tool call individually: it judges, from the tool, its input, and the session content so far, whether the call is safe to execute or high-risk, and evaluates it to allow when judged safe and to deny when judged high-risk. A call the server cannot reach a judgement on evaluates to ask, or for some causes to deny, for example when the organization is out of credits or has reached a spend limit.

                  - `default_config: BetaManagedAgentsAgentToolsetDefaultConfig`

                    Resolved default configuration for agent tools.

              - `version: number`

                Version of the agent the snapshot was taken from.

                format: int32

      - `name: string`

        Human-readable name of the agent.

      - `skills: array of BetaManagedAgentsSandboxSkill`

        Folders of skills available to the agent, with `{session_id}` filled in.

        - `BetaManagedAgentsSandboxPathSkill object`

          A folder in the session's sandbox that contains skills, as returned in API responses.

        - `BetaManagedAgentsS3MountSkill object`

          An S3 folder that contains skills, as returned in API responses.

      - `system: string or null`

        System prompt. Null if unset.

      - `tools: array of BetaManagedAgentsBedrockAgentTool`

        Tool configurations available to the agent.

        - `BetaManagedAgentsAgentToolset20260401 object`

        - `BetaManagedAgentsMCPToolset object`

        - `BetaManagedAgentsCustomTool object`

          A custom tool as returned in API responses.

        - `BetaManagedAgentsMemoryToolset20261030 object`

          The memory toolset of an agent, with every default filled in.

      - `version: number`

        Version of the agent the session was created from.

        format: int32

    - `budget: optional BetaManagedAgentsBudgetLimit or null`

      The session's budget after the update: the new budget when set or replaced, or null when the update removed it. Present only when the update changed the budget.

      - `type: "limit"`

      - `max_list_cost: BetaMonetaryAmount`

        Maximum list cost the session may accrue. List price is used regardless of any negotiated discount, so the cap fires at or before the actual charge.

        - `amount: string`

          Amount in minor units of the currency, as an integer decimal string with no leading zeros: "2500" is $25.00 and "50" is fifty cents. A string rather than a number so no float rounding is ever applied.

          maxLength: 19, pattern: ^(0|[1-9]\d*)$

        - `currency: BetaCurrency`

          Uppercase ISO-4217 currency code. `USD` is the only currency currently supported; the accepted set is closed and grows only when a new currency is priced.

    - `metadata: optional map[string]`

      The session's full metadata after the update, when this field has entries. If the field is absent or `{}`, the metadata did not change or was cleared. To get the metadata, read the session.

    - `title: optional string`

      The session's new title. Present only when the update changed it.

  - `BetaManagedAgentsSessionDeletedEvent object`

    Emitted when a session has been deleted. Terminates any active event stream — no further events will be emitted for this session.

    - `type: "session.deleted"`

    - `id: string`

      Unique identifier for this event.

    - `processed_at: string`

      Timestamp when the session was deleted.

      format: date-time

  - `BetaManagedAgentsSessionUsageEvent object`

    Periodic snapshot of the session's cumulative usage and tracked list cost.

    - `type: "session.usage"`

    - `id: string`

      Unique identifier for this event.

    - `processed_at: string`

      Timestamp when the snapshot was taken.

      format: date-time

    - `usage: BetaManagedAgentsSessionUsageSnapshot`

      The session's cumulative usage at the snapshot time.

      - `active_seconds: optional number`

        Cumulative time in seconds during which the session had at least one thread in running status. Overlapping activity from concurrent threads is counted once. This is the duration the session's runtime cost is priced on.

        format: double

      - `cache_creation: optional BetaManagedAgentsCacheCreationUsage`

        Tokens used to create prompt cache entries, broken down by cache TTL.

        - `ephemeral_1h_input_tokens: optional number`

          Tokens used to create 1-hour ephemeral cache entries.

          format: int64

        - `ephemeral_5m_input_tokens: optional number`

          Tokens used to create 5-minute ephemeral cache entries.

          format: int64

      - `cache_read_input_tokens: optional number`

        Total tokens read from prompt cache.

        format: int64

      - `input_tokens: optional number`

        Total input tokens consumed across all turns.

        format: int64

      - `list_cost: optional BetaMonetaryAmount`

        Cumulative list cost of the session across all turns, priced at public list rates.

      - `output_tokens: optional number`

        Total output tokens generated across all turns.

        format: int64

      - `server_tool_use: optional BetaManagedAgentsServerToolUsage`

        Cumulative server-executed tool usage across all turns.

        - `web_fetch_requests: optional number`

          Number of server-executed web fetch requests.

          format: int32

        - `web_search_requests: optional number`

          Number of server-executed web search requests.

          format: int32

    - `budget: optional BetaManagedAgentsBudgetLimit or null`

      The session's configured budget at the snapshot time, or null when the session has no budget.

  - `BetaManagedAgentsBedrockAgentMCPElicitationEvent object`

    An MCP server needs a person to act before it can finish a tool call, for example to sign in or give consent at a link. MCP calls this an elicitation. The person is the one who signed in through an identity provider and created the session: the `person_actor` in the session's `created_by`. The service sends this event only on a session that a person created and whose agent names a gateway that takes the person's token. On any other session, for example one whose `created_by` is a `role_actor`, a tool call whose MCP server asks ends with an error result.

    Show the request to the person, then send a `user.mcp_elicitation_response` event. Until then, or until a `user.interrupt` reaches the thread, the call waits. Such an interrupt ends the tool call with an error result, and the service applies no answer after it. The wait has no default answer and no time limit, but you can answer only while the session accepts events: a terminated or archived session accepts none. If the person needs a new link, send `accept`. A new link comes only if the MCP server asks again.

    Act on this event when it arrives. Do not wait for `session.status_idle`, which comes only when every thread is idle. The `session.thread_status_idle` event of the waiting thread has `stop_reason.type` `requires_action`, and its `stop_reason.event_ids` holds this event's id.

    - `type: "agent.mcp_elicitation"`

    - `id: string`

      Identifier for this event. A child thread's event has two copies, one in each stream, with the same id. A `user.mcp_elicitation_response` names it in `mcp_elicitation_id`.

      pattern: ^sevt_(local_)?01[1-9A-HJ-NP-Za-km-z]{22}$

    - `mcp_server_name: string`

      Name of the MCP server that asks. It is the same name as on the `agent.mcp_tool_use` event of the waiting call, and it names an entry of `mcp_servers` on the agent whose thread made the call.

    - `mcp_tool_use_id: string`

      The id of the `agent.mcp_tool_use` event of the waiting call. That event has the tool's name. If a child thread made the call, that event may be in the child thread's stream and not in the primary thread's stream. On the primary thread's copy of this event, `session_thread_id` names that thread.

      pattern: ^sevt_(local_)?01[1-9A-HJ-NP-Za-km-z]{22}$

    - `processed_at: string`

      Timestamp when this event was processed.

      format: date-time

    - `request: BetaManagedAgentsBedrockMCPElicitationRequest`

      What the MCP server asks the person to do.

      - `BetaManagedAgentsBedrockMCPElicitationURLRequest object`

        A link that the MCP server asks the person to open. The MCP server writes both the link and the message, and the service checks the form of the link and its host, not the page that it leads to. Every AWS account shares that host, so the host does not show who made the link or where it leads. Treat the link and the message as untrusted content from the MCP server. Show the person the whole link and which MCP server asks (`mcp_server_name` on the `agent.mcp_elicitation` event). Do not fetch or open the link until the person chooses to. Open it in a browser view that neither your application nor a model can read.

        - `type: "url"`

        - `message: string`

          Plain text from the MCP server, at most 10,000 characters. Empty when the MCP server gave none. The service takes the link out of this text: a word that holds the link's host reads `[link removed]`, and the whole text reads `[link removed]` when another word holds a part of the link that can be secret. Show it as plain text. Do not turn any address in it into a clickable link.

        - `url: string or null`

          The link, an `https` address of at most 8,192 bytes on the host `bedrock-agentcore.{region}.amazonaws.com`, where `{region}` is the AWS Region in the gateway's `gateway_arn`, with no port, user name or password. Only the person who created the session can read it. Every other caller gets null: to get the link, your application must read this event while signed in as that person.

    - `session_thread_id: string or null`

      The id of the child thread that made the call. It has a value only on the copy of this event in the primary thread's stream. Null on the child thread's own stream, and when the primary thread made the call. Both copies have the same `id`, so answer once.

      pattern: ^sthr_(local_)?01[1-9A-HJ-NP-Za-km-z]{22}$

  - `BetaManagedAgentsBedrockUserMCPElicitationResponseEvent object`

    An answer to an `agent.mcp_elicitation`, as the service returns it. The event list holds only the answer that the service applied. The response to your send-events request holds this event for every answer, even for an answer that the service did not apply.

    - `type: "user.mcp_elicitation_response"`

    - `id: string`

      Unique identifier for this event.

      pattern: ^sevt_(local_)?01[1-9A-HJ-NP-Za-km-z]{22}$

    - `mcp_elicitation_id: string`

      The id of the `agent.mcp_elicitation` event that this answers.

      pattern: ^sevt_(local_)?01[1-9A-HJ-NP-Za-km-z]{22}$

    - `processed_at: string or null`

      Timestamp when the service applied the answer. Null until then, so it is always null in the response to your send-events request.

      format: date-time

    - `response: BetaManagedAgentsBedrockMCPElicitationResponse`

      The answer. More types can be added: if you read a type that you do not recognize, treat the elicitation as answered.

      - `BetaManagedAgentsBedrockMCPElicitationAccept object`

        Send this in any of three cases: your application has completed the consent (see the parameters of `user.mcp_elicitation_response`), the person has already given the same consent at a different link, or the person needs a new link. The service then makes the tool call again with the same input, and writes no second `agent.mcp_tool_use` event. If the tool is by then removed or disabled, or the `mcp_servers` entry of that name has changed, the service does not make the call, and the tool call ends with an error result. If the first call already changed something, that change can happen twice. `accept` does not show that the consent succeeded: only the MCP server knows that, and it can ask again with a new `agent.mcp_elicitation`.

        - `type: "accept"`

      - `BetaManagedAgentsBedrockMCPElicitationDecline object`

        The person said no. The tool call ends with an error result.

        - `type: "decline"`

      - `BetaManagedAgentsBedrockMCPElicitationCancel object`

        The person left without choosing. The tool call ends with an error result.

        - `type: "cancel"`

    - `sent_by: BetaManagedAgentsCallerIdentity or null`

      The caller that sent this event. Null when no sender was recorded.

    - `session_thread_id: string or null`

      The id of the child thread that waited. Null if the primary thread made the call. It can also be null in the response to your send-events request, for an answer that the service did not apply. This event is in the primary thread's stream.

      pattern: ^sthr_(local_)?01[1-9A-HJ-NP-Za-km-z]{22}$

  - `BetaManagedAgentsSpanModelRequestStartEvent object`

    Emitted when a model request is initiated by the agent.

    - `type: "span.model_request_start"`

    - `id: string`

      Unique identifier for this event.

    - `processed_at: string`

      Timestamp when the model request started.

      format: date-time

  - `BetaManagedAgentsSpanModelRequestEndEvent object`

    Emitted when a model request completes.

    - `type: "span.model_request_end"`

    - `id: string`

      Unique identifier for this event.

    - `is_error: boolean or null`

      Whether the model request resulted in an error.

    - `model_request_start_id: string`

      The id of the corresponding `span.model_request_start` event.

    - `model_usage: BetaManagedAgentsSpanModelUsage`

      Token usage for this model request.

      - `cache_creation_input_tokens: number`

        Tokens used to create prompt cache in this request.

        format: int32

      - `cache_read_input_tokens: number`

        Tokens read from prompt cache in this request.

        format: int32

      - `input_tokens: number`

        Input tokens consumed by this request.

        format: int32

      - `output_tokens: number`

        Output tokens generated by this request.

        format: int32

      - `speed: optional "standard" or "fast" or null`

        Inference speed tier this request actually ran at. Mirrors `usage.speed` on /v1/messages. Only present when the fast-mode beta is active.

        - `"standard"`

        - `"fast"`

    - `processed_at: string`

      Timestamp when the model request completed.

      format: date-time

  - `BetaManagedAgentsSpanOutcomeEvaluationStartEvent object`

    Emitted when an outcome evaluation cycle begins.

    - `type: "span.outcome_evaluation_start"`

    - `id: string`

      Unique identifier for this event.

    - `iteration: number`

      0-indexed revision cycle. 0 is the first evaluation; 1 is the re-evaluation after the first revision; etc.

      format: int32

    - `outcome_id: string`

      The `outc_` ID of the outcome being evaluated.

    - `processed_at: string`

      Timestamp when outcome evaluation started.

      format: date-time

  - `BetaManagedAgentsSpanOutcomeEvaluationOngoingEvent object`

    Periodic heartbeat emitted while an outcome evaluation cycle is in progress. Distinguishes 'evaluation is actively running' from 'evaluation is stuck' between the corresponding `span.outcome_evaluation_start` and `span.outcome_evaluation_end` events.

    - `type: "span.outcome_evaluation_ongoing"`

    - `id: string`

      Unique identifier for this event.

    - `iteration: number`

      0-indexed revision cycle, matching the corresponding `span.outcome_evaluation_start`.

      format: int32

    - `outcome_id: string`

      The `outc_` ID of the outcome being evaluated.

    - `processed_at: string`

      Timestamp when this heartbeat was emitted.

      format: date-time

  - `BetaManagedAgentsSpanOutcomeEvaluationEndEvent object`

    Emitted when an outcome evaluation cycle completes. Carries the verdict and aggregate token usage. A verdict of `needs_revision` means another evaluation cycle follows; `satisfied`, `max_iterations_reached`, `failed`, or `interrupted` are terminal — no further evaluation cycles follow.

    - `type: "span.outcome_evaluation_end"`

    - `id: string`

      Unique identifier for this event.

    - `explanation: string`

      Human-readable explanation of the verdict. For `needs_revision`, describes which criteria failed and why.

    - `iteration: number`

      0-indexed revision cycle, matching the corresponding `span.outcome_evaluation_start`.

      format: int32

    - `outcome_evaluation_start_id: string`

      The id of the corresponding `span.outcome_evaluation_start` event.

    - `outcome_id: string`

      The `outc_` ID of the outcome being evaluated.

    - `processed_at: string`

      Timestamp when outcome evaluation ended.

      format: date-time

    - `result: string`

      Evaluation verdict. 'satisfied': criteria met, session goes idle. 'needs_revision': criteria not met, another revision cycle follows. 'max_iterations_reached': evaluation budget exhausted with criteria still unmet — one final acknowledgment turn follows before the session goes idle, but no further evaluation runs. 'failed': grader determined the rubric does not apply to the deliverables. 'interrupted': user sent an interrupt while evaluation was in progress.

    - `usage: BetaManagedAgentsSpanModelUsage`

      Aggregate token usage for this evaluation cycle. Sums across all grader model requests within the cycle.

- `next_page: optional string`

  Opaque cursor for the next page. Omitted when there are no more results.

  pattern: ^page_[A-Za-z0-9_-]+$

#### Example

```bash
curl https://bedrock.$AWS_REGION.amazonaws.com/anthropic/v1/sessions/$SESSION_ID/threads/$THREAD_ID/events \
    -H 'anthropic-version: 2026-10-21' \
    -H 'anthropic-beta: managed-agents-2026-04-01' \
    --aws-sigv4 "aws:amz:$AWS_REGION:bedrock" \
    --user "$AWS_ACCESS_KEY_ID:$AWS_SECRET_ACCESS_KEY" \
    -H "x-amz-security-token: $AWS_SESSION_TOKEN"
```

##### Response (200)

```json
{
  "data": [
    {
      "id": "sevt_011CZkZGPp1iBcp4kaQSihUm",
      "content": [
        {
          "text": "Summarize claim 2291.",
          "type": "text"
        }
      ],
      "sent_by": {
        "arn": "arn:aws:iam::111122223333:role/ExampleRole",
        "role_id": "AROAEXAMPLEID",
        "type": "role_actor"
      },
      "type": "user.message",
      "processed_at": "2026-03-15T10:00:00Z"
    }
  ],
  "next_page": "page_N"
}
```

### Stream Session Thread Events

**GET** `/anthropic/v1/sessions/{session_id}/threads/{thread_id}/stream`

Streams the thread's events. The result of a built-in tool call can be a `user.tool_result` event or an `agent.tool_result` event, so handle both.

#### Path parameters

- `session_id: string`

  Unique identifier of the session the thread belongs to.

- `thread_id: string`

  Thread ID to stream events from.

#### Query parameters

- `"event_deltas[]": optional array of BetaManagedAgentsBedrockDeltaType`

  When set, this connection also receives streaming deltas (`event_start`, `event_delta`) while an event is being produced, before the event itself arrives. Deltas are best-effort; when the final event is produced it carries the complete content. A model request that ends early (an error or interrupt) produces no final event — its terminal `span.model_request_end` closes the preview. Accepts one or more event types to preview and may be repeated: `agent.message` streams `content_delta` fragments; `agent.thinking` is start-only — a signal that the agent has begun extended thinking, concluded by the `agent.thinking` event itself. Only previews of the requested event types are sent.

  - `"agent.message"`

  - `"agent.thinking"`

#### Headers

- `"anthropic-version": optional string`

  The version of the Claude API you want to use.

  Read more about versioning and our version history [here](https://platform.claude.com/docs/en/api/versioning?sdk=http).

- `"anthropic-beta": optional array of AnthropicBeta`

  This endpoint is in beta: requests must send `managed-agents-2026-04-01` in this header.

  - `string`

  - `"computer-use-2024-10-22"`

  - `"computer-use-2025-01-24"`

  - `"output-128k-2025-02-19"`

  - `"mcp-client-2025-04-04"`

  - `"mcp-client-2025-11-20"`

  - `"dev-full-thinking-2025-05-14"`

  - `"interleaved-thinking-2025-05-14"`

  - `"code-execution-2025-05-22"`

  - `"context-1m-2025-08-07"`

  - `"context-management-2025-06-27"`

  - `"model-context-window-exceeded-2025-08-26"`

  - `"fast-mode-2026-02-01"`

  - `"output-300k-2026-03-24"`

  - `"user-profiles-2026-03-24"`

  - `"user-profiles-2026-08-18"`

  - `"user-profiles-2026-09-04"`

  - `"advisor-tool-2026-03-01"`

  - `"managed-agents-2026-04-01"`

  - `"dreaming-2026-04-21"`

  - `"thinking-token-count-2026-05-13"`

  - `"server-side-fallback-2026-06-01"`

  - `"server-side-fallback-2026-07-01"`

  - `"fallback-credit-2026-06-01"`

  - `"fallback-credit-2026-07-01"`

  - `"agent-memory-2026-07-22"`

  - `"mid-conversation-tool-changes-2026-07-01"`

  - `"compact-2026-01-12"`

  - `"computer-use-2025-11-24"`

  - `"mcp-tunnels-2026-06-22"`

  - `"structured-outputs-2025-11-13"`

  - `"task-budgets-2026-03-13"`

  - `"thinking-display-updates-2026-08-18"`

  - `"mid-conversation-output-config-2026-07-01"`

  - `"thinking-binding-controls-2026-08-01"`

  - `"mid-conversation-system-clear-at-2026-08-21"`

  - `"compact-2026-09-04"`

  - `"inline-tools-2026-09-15"`

  - `"mcp-client-2026-09-15"`

  - `"ce-plugins-2026-09-01"`

  - `"spend-limit-reads-2026-09-26"`

  - `"telemetry-destinations-2026-08-11"`

  - `"webhooks-2026-10-07"`

  - `"admin-user-sign-out-2026-10-08"`

  - `"message-threads-2026-08-12"`

  - `"analytics-usage-cost-2026-08-24"`

  - `"experimental-claude-tag-2026-10-21"`

  - `"admin-ip-allowlist-2026-10-22"`

  - `"ce-claude-code-managed-settings-2026-10-06"`

  - `"ce-connectors-2026-09-16"`

  - `"ce-project-tags-2026-10-09"`

  - `"efs-2026-10-01"`

  - `"google-managed-data-controls-2026-09-01"`

  - `"mcp-client-2026-11-21"`

  - `"platform-efs-attestation-2026-11-05"`

  - `"resumption-2026-10-08"`

  - `"thinking-display-titles-2026-12-01"`

  - `"user-profiles-billing-2026-10-01"`

#### Returns

- `BetaManagedAgentsStreamBedrockSessionThreadEvents = BetaManagedAgentsBedrockUserMessageEvent or BetaManagedAgentsBedrockUserInterruptEvent or BetaManagedAgentsBedrockUserToolConfirmationEvent or 36 more`

  Server-sent event in a single thread's stream.

  - `BetaManagedAgentsBedrockUserMessageEvent object`

    A user message event in the session conversation.

    - `type: "user.message"`

    - `id: string`

      Unique identifier for this event.

      pattern: ^sevt_(local_)?01[1-9A-HJ-NP-Za-km-z]{22}$

    - `content: array of BetaManagedAgentsTextBlock or BetaManagedAgentsImageBlock or BetaManagedAgentsDocumentBlock or BetaManagedAgentsRedactedBlock`

      Array of content blocks comprising the user message.

      - `BetaManagedAgentsTextBlock object`

        Regular text content.

        - `type: "text"`

        - `text: string`

          The text content.

          minLength: 1

      - `BetaManagedAgentsImageBlock object`

        Image content specified directly as base64 data or as a reference via a URL.

        - `type: "image"`

        - `source: BetaManagedAgentsBase64ImageSource or BetaManagedAgentsURLImageSource or BetaManagedAgentsFileImageSource`

          The source of the image data.

          - `BetaManagedAgentsBase64ImageSource object`

            Base64-encoded image data.

            - `type: "base64"`

            - `data: string`

              Base64-encoded image data.

              minLength: 1

            - `media_type: string`

              MIME type of the image (e.g., "image/png", "image/jpeg", "image/gif", "image/webp").

              minLength: 1

          - `BetaManagedAgentsURLImageSource object`

            Image referenced by URL.

            - `type: "url"`

            - `url: string`

              URL of the image to fetch.

              minLength: 1

          - `BetaManagedAgentsFileImageSource object`

            Image referenced by file ID.

            - `type: "file"`

            - `file_id: string`

              ID of a previously uploaded file.

              minLength: 1

      - `BetaManagedAgentsDocumentBlock object`

        Document content, either specified directly as base64 data, as text, or as a reference via a URL.

        - `type: "document"`

        - `source: BetaManagedAgentsBase64DocumentSource or BetaManagedAgentsPlainTextDocumentSource or BetaManagedAgentsURLDocumentSource or BetaManagedAgentsFileDocumentSource`

          The source of the document data.

          - `BetaManagedAgentsBase64DocumentSource object`

            Base64-encoded document data.

            - `type: "base64"`

            - `data: string`

              Base64-encoded document data.

              minLength: 1

            - `media_type: string`

              MIME type of the document (e.g., "application/pdf").

              minLength: 1

          - `BetaManagedAgentsPlainTextDocumentSource object`

            Plain text document content.

            - `type: "text"`

            - `data: string`

              The plain text content.

              minLength: 1

            - `media_type: "text/plain"`

              MIME type of the text content. Must be "text/plain".

          - `BetaManagedAgentsURLDocumentSource object`

            Document referenced by URL.

            - `type: "url"`

            - `url: string`

              URL of the document to fetch.

              minLength: 1

          - `BetaManagedAgentsFileDocumentSource object`

            Document referenced by file ID.

            - `type: "file"`

            - `file_id: string`

              ID of a previously uploaded file.

              minLength: 1

        - `context: optional string or null`

          Additional context about the document for the model.

        - `title: optional string or null`

          The title of the document.

      - `BetaManagedAgentsRedactedBlock object`

        Placeholder for content withheld by Anthropic model policy.

        - `type: "redacted"`

    - `sent_by: BetaManagedAgentsCallerIdentity or null`

      The caller that sent this event. Null when no sender was recorded.

      - `BetaManagedAgentsPersonActor object`

        A person who signed in through an identity provider.

        - `type: "person_actor"`

        - `issuer: string`

          The person's identity provider.

          maxLength: 512

        - `subject: string`

          The person's subject at that identity provider.

          maxLength: 1024

      - `BetaManagedAgentsRoleActor object`

        An IAM role.

        - `type: "role_actor"`

        - `arn: string`

          The IAM role's ARN.

          maxLength: 768

        - `role_id: string`

          The IAM role's unique ID.

          maxLength: 128

      - `BetaManagedAgentsIAMUserActor object`

        An IAM user.

        - `type: "iam_user_actor"`

        - `arn: string`

          The IAM user's ARN at the time of the request. Renaming the user changes its ARN and not its ID.

          maxLength: 768

        - `iam_user_id: string`

          The IAM user's unique ID.

          maxLength: 128

      - `BetaManagedAgentsRootUserActor object`

        The root user of an AWS account.

        - `type: "root_user_actor"`

        - `arn: string`

          The root user's ARN.

          maxLength: 768

    - `processed_at: optional string`

      Timestamp when the agent finished processing this message. Omitted while the event is queued.

      format: date-time

  - `BetaManagedAgentsBedrockUserInterruptEvent object`

    An interrupt event that pauses agent execution and returns control to the user.

    - `type: "user.interrupt"`

    - `id: string`

      Unique identifier for this event.

      pattern: ^sevt_(local_)?01[1-9A-HJ-NP-Za-km-z]{22}$

    - `sent_by: BetaManagedAgentsCallerIdentity or null`

      The caller that sent this event. Null when no sender was recorded.

    - `processed_at: optional string`

      Timestamp when the interrupt was processed. Omitted while the event is queued.

      format: date-time

    - `session_thread_id: optional string`

      If absent, interrupts every non-archived thread in a multiagent session (or the primary alone in a single-agent session). If present, interrupts only the named thread.

      pattern: ^sthr_(local_)?01[1-9A-HJ-NP-Za-km-z]{22}$

  - `BetaManagedAgentsBedrockUserToolConfirmationEvent object`

    A tool confirmation event that approves or denies a pending tool execution.

    - `type: "user.tool_confirmation"`

    - `id: string`

      Unique identifier for this event.

      pattern: ^sevt_(local_)?01[1-9A-HJ-NP-Za-km-z]{22}$

    - `result: "allow" or "deny"`

      The confirmation result: 'allow' or 'deny'.

      - `"allow"`

      - `"deny"`

    - `sent_by: BetaManagedAgentsCallerIdentity or null`

      The caller that sent this event. Null when no sender was recorded.

    - `tool_use_id: string`

      The id of the `agent.tool_use`, `agent.mcp_tool_use` or `agent.custom_tool_use` event this confirmation answers. That event has `evaluated_permission` `ask`. A `session.status_idle` event's `stop_reason.event_ids` field can also list the id, but that event can come much later, or never.

      pattern: ^(sevt_|toolu_)[A-Za-z0-9_-]+$

    - `deny_message: optional string`

      Message providing context for a 'deny' decision.

    - `processed_at: optional string`

      Timestamp when the confirmation was processed. Omitted while the event is queued.

      format: date-time

    - `session_thread_id: optional string`

      Set by the server to the subagent thread this confirmation was routed to. Omitted when it was routed to the primary thread.

      pattern: ^sthr_(local_)?01[1-9A-HJ-NP-Za-km-z]{22}$

  - `BetaManagedAgentsBedrockUserCustomToolResultEvent object`

    Event sent by the client providing the result of a custom tool execution.

    - `type: "user.custom_tool_result"`

    - `id: string`

      Unique identifier for this event.

      pattern: ^sevt_(local_)?01[1-9A-HJ-NP-Za-km-z]{22}$

    - `custom_tool_use_id: string`

      The id of the `agent.custom_tool_use` event this result corresponds to. A `session.status_idle` event's `stop_reason.event_ids` field can also list the id, but that event can come much later, or never.

    - `sent_by: BetaManagedAgentsCallerIdentity or null`

      The caller that sent this event. Null when no sender was recorded.

    - `content: optional array of BetaManagedAgentsTextBlock or BetaManagedAgentsImageBlock or BetaManagedAgentsDocumentBlock or BetaManagedAgentsSearchResultBlock`

      The result content returned by the tool.

      - `BetaManagedAgentsTextBlock object`

        Regular text content.

      - `BetaManagedAgentsImageBlock object`

        Image content specified directly as base64 data or as a reference via a URL.

      - `BetaManagedAgentsDocumentBlock object`

        Document content, either specified directly as base64 data, as text, or as a reference via a URL.

      - `BetaManagedAgentsSearchResultBlock object`

        A block containing a web search result.

        - `type: "search_result"`

        - `citations: BetaManagedAgentsSearchResultCitations`

          Citation settings for this search result.

          - `enabled: boolean`

            Whether citations are enabled for this search result.

        - `content: array of BetaManagedAgentsSearchResultContent`

          Array of text content blocks from the search result.

          - `type: "text"`

          - `text: string`

            The text content.

            minLength: 1

        - `source: string`

          The URL source of the search result.

          minLength: 1

        - `title: string`

          The title of the search result.

          minLength: 1

    - `is_error: optional boolean`

      Whether the tool execution resulted in an error.

    - `processed_at: optional string`

      Timestamp when this result was processed. Omitted while the event is queued.

      format: date-time

    - `session_thread_id: optional string`

      Set by the server to the subagent thread this result was routed to. Omitted when it was routed to the primary thread.

      pattern: ^sthr_(local_)?01[1-9A-HJ-NP-Za-km-z]{22}$

  - `BetaManagedAgentsBedrockUserDefineOutcomeEvent object`

    A stored `user.define_outcome` event. It holds the server-generated `outcome_id` that the `span.outcome_evaluation_*` events reference. Amazon Bedrock does not support outcomes: a request that sends this event fails with a 400 error. When the error has details, `error.details.error_code` is `feature_unsupported_on_platform`.

    - `type: "user.define_outcome"`

    - `id: string`

      Unique identifier for this event.

      pattern: ^sevt_(local_)?01[1-9A-HJ-NP-Za-km-z]{22}$

    - `description: string`

      What the agent should produce. Copied from the input event.

    - `max_iterations: number or null`

      Evaluate-then-revise cycles before giving up. Null when the input event set none.

      format: int32

    - `outcome_id: string`

      Server-generated `outc_` ID for this outcome. Referenced by `span.outcome_evaluation_*` events and the session's `outcome_evaluations` list.

      pattern: ^outc_(local_)?01[1-9A-HJ-NP-Za-km-z]{22}$

    - `processed_at: string`

      The arrival time while the outcome waits, then the time the server processed the event.

      format: date-time

    - `rubric: BetaManagedAgentsFileRubric or BetaManagedAgentsTextRubric`

      How to grade the outcome.

      - `BetaManagedAgentsFileRubric object`

        Rubric referenced by a file uploaded via the Files API.

        - `type: "file"`

        - `file_id: string`

          ID of the rubric file.

      - `BetaManagedAgentsTextRubric object`

        Rubric content provided inline as text.

        - `type: "text"`

        - `content: string`

          Rubric content. Plain text or markdown — the grader treats it as freeform text.

    - `sent_by: BetaManagedAgentsCallerIdentity or null`

      The caller that sent this event. Null when no sender was recorded.

  - `BetaManagedAgentsUserToolResultEvent object`

    Event sent by the client providing the result of an agent-toolset tool execution. Only valid on `self_hosted` environments, where sandbox-routed tools are executed by the client rather than the server.

    - `type: "user.tool_result"`

    - `id: string`

      Unique identifier for this event.

    - `tool_use_id: string`

      The id of the `agent.tool_use` event this result corresponds to, which can be found in the last `session.status_idle` [event's](https://platform.claude.com/docs/en/api/beta/sessions/events/list?sdk=http#beta_managed_agents_session_requires_action.event_ids) `stop_reason.event_ids` field. If the session has `async_tools` enabled, the session may never enter the idle state, so watch for `agent.tool_use` events and not session status. Run a call only if its `evaluated_permission` is `allow`, or after a `user.tool_confirmation` allows it.

    - `content: optional array of BetaManagedAgentsTextBlock or BetaManagedAgentsImageBlock or BetaManagedAgentsDocumentBlock or BetaManagedAgentsSearchResultBlock`

      The result content returned by the tool.

      - `BetaManagedAgentsTextBlock object`

        Regular text content.

      - `BetaManagedAgentsImageBlock object`

        Image content specified directly as base64 data or as a reference via a URL.

      - `BetaManagedAgentsDocumentBlock object`

        Document content, either specified directly as base64 data, as text, or as a reference via a URL.

      - `BetaManagedAgentsSearchResultBlock object`

        A block containing a web search result.

    - `is_error: optional boolean or null`

      Whether the tool execution resulted in an error.

    - `processed_at: optional string or null`

      Timestamp when this result was processed.

      format: date-time

    - `session_thread_id: optional string or null`

      Set by the server to the subagent thread this result was routed to. Omitted when it was routed to the primary thread.

  - `BetaManagedAgentsBedrockSystemMessageEvent object`

    A mid-conversation system message event. Carries system-role content that is appended to the session as a `role: "system"` turn.

    - `type: "system.message"`

    - `id: string`

      Unique identifier for this event.

      pattern: ^sevt_(local_)?01[1-9A-HJ-NP-Za-km-z]{22}$

    - `content: array of BetaManagedAgentsSystemContentBlock`

      System content blocks. Text-only.

      - `type: "text"`

      - `text: string`

        The text content.

        minLength: 1

    - `sent_by: BetaManagedAgentsCallerIdentity or null`

      The caller that sent this event. Null when no sender was recorded.

    - `processed_at: optional string`

      Timestamp when this system message was processed. Omitted while the event is queued.

      format: date-time

  - `BetaManagedAgentsAgentCustomToolUseEvent object`

    Event emitted when the agent calls a custom tool. When `evaluated_permission` is present, act on it as soon as this event arrives, without waiting for `session.status_idle`: on `allow`, run the tool and send `user.custom_tool_result`; on `ask`, send `user.tool_confirmation`; on `deny`, do not run the tool. The session stays `running` while it has other work to do, so an idle event for this call can come much later, or never. When `evaluated_permission` is absent, no decision is shown and the server may have refused the call: run it only once a `session.status_idle` lists its id in `stop_reason.event_ids`, even if that takes a long time or never happens. In either case, the server can close a call before the client answers it, for example at an interrupt: a result for this event's id that the client did not send then appears on the thread that made the call. The call is then over: do not start the tool, stop it if it is running, and send nothing more for this id.

    - `type: "agent.custom_tool_use"`

    - `id: string`

      Unique identifier for this event.

    - `input: map[unknown]`

      Input parameters for the tool call.

    - `name: string`

      Name of the custom tool being called.

    - `processed_at: string`

      Timestamp when this tool use was processed.

      format: date-time

    - `evaluated_permission: optional BetaManagedAgentsAgentEvaluatedPermission`

      The server's permission decision for this call. allow: the call waits for the client to run the tool and send `user.custom_tool_result`. ask: the call waits for a `user.tool_confirmation` naming this event's id; if the client allows the call, it then runs the tool and sends `user.custom_tool_result` for the same id, and no new `agent.custom_tool_use` event comes for it. deny: the call is not for the client to run; the server closes it with an error result itself, and any result the client sends for this id has no effect. Can be absent, for example on events recorded before custom tools carried a permission policy. An absent value is not a decision, and the server may have refused the call: run such a call only once a `session.status_idle` lists its id in `stop_reason.event_ids`. If `evaluated_permission` is present, do not wait for an idle event.

      - `"allow"`

      - `"ask"`

      - `"deny"`

    - `evaluation: optional BetaManagedAgentsAgentToolEvaluation`

      Which resolved permission_policy produced evaluated_permission: always_allow, always_ask, or auto (with the server's per-invocation judgement). Absent when evaluated_permission is absent, and when the server refused the call before any policy applied (for example, the tool was removed from the session); such a refusal has evaluated_permission deny.

      - `BetaManagedAgentsAgentToolEvaluationAlwaysAllow object`

        The resolved permission_policy was always_allow; accompanies evaluated_permission "allow".

        - `type: "always_allow"`

      - `BetaManagedAgentsAgentToolEvaluationAlwaysAsk object`

        The resolved permission_policy was always_ask; accompanies evaluated_permission "ask".

        - `type: "always_ask"`

      - `BetaManagedAgentsAgentToolEvaluationAuto object`

        The resolved permission_policy was auto: the server judged this invocation individually.

        - `type: "auto"`

        - `evaluated_permission: BetaManagedAgentsAgentAutoEvaluatedPermission`

          The server's judgement for this invocation.

          - `BetaManagedAgentsAgentAutoEvaluatedPermissionAllow object`

            The server judged the invocation safe to execute without client approval.

            - `type: "allow"`

          - `BetaManagedAgentsAgentAutoEvaluatedPermissionAsk object`

            The server reached no judgement; the invocation is held for client approval.

            - `type: "ask"`

            - `reason_code: string`

              The judgement's grounds in registry-bound terms, for client branching and audit rather than end-user display. Open registry; currently "indeterminate" (no judgement was reached). Clients must tolerate values outside this set.

              maxLength: 64

          - `BetaManagedAgentsAgentAutoEvaluatedPermissionDeny object`

            The server judged the invocation high-risk, or reached no judgement and did not hold it for client approval (for example, because the organization is out of credits or has reached a spend limit): it is not executed, and an error tool result is appended in its place.

            - `type: "deny"`

            - `reason_code: string`

              The judgement's grounds in registry-bound terms. Open registry; currently "high_risk" (judged high-risk; the call does not run) and "indeterminate" (no judgement was reached; the call does not run). Clients must tolerate values outside this set.

              maxLength: 64

    - `session_thread_id: optional string or null`

      When set, this event was cross-posted from a subagent's thread to surface its custom tool use on the primary thread's stream. Empty on the thread's own events. Informational only: the server routes the matching `user.custom_tool_result` by `custom_tool_use_id`, so clients do not send it back.

  - `BetaManagedAgentsAgentMessageEvent object`

    An agent response event in the session conversation.

    - `type: "agent.message"`

    - `id: string`

      Unique identifier for this event.

    - `content: array of BetaManagedAgentsTextBlock or BetaManagedAgentsRedactedBlock`

      Array of text blocks comprising the agent response.

      - `BetaManagedAgentsTextBlock object`

        Regular text content.

      - `BetaManagedAgentsRedactedBlock object`

        Placeholder for content withheld by Anthropic model policy.

    - `processed_at: string`

      Timestamp when this response was generated.

      format: date-time

  - `BetaManagedAgentsAgentThinkingEvent object`

    Indicates the agent is making forward progress via extended thinking. A progress signal, not a content carrier.

    - `type: "agent.thinking"`

    - `id: string`

      Unique identifier for this event.

    - `processed_at: string`

      Timestamp when this thinking was produced.

      format: date-time

  - `BetaManagedAgentsAgentMCPToolUseEvent object`

    Event emitted when the agent invokes a tool provided by an MCP server.

    - `type: "agent.mcp_tool_use"`

    - `id: string`

      Unique identifier for this event.

    - `input: map[unknown]`

      Input parameters for the tool call.

    - `mcp_server_name: string`

      Name of the MCP server providing the tool.

    - `name: string`

      Name of the MCP tool being used.

    - `processed_at: string`

      Timestamp when this event was processed.

      format: date-time

    - `evaluated_permission: optional BetaManagedAgentsAgentEvaluatedPermission`

      The evaluated permission policy for this tool invocation.

    - `evaluation: optional BetaManagedAgentsAgentToolEvaluation`

      Which resolved permission_policy produced evaluated_permission: always_allow, always_ask, or auto (with the server's per-invocation judgement). Absent only when the server refused the call before any policy applied (for example, the named tool is not enabled in the session); such a refusal has evaluated_permission deny. An event recorded before this field existed reads as the arm its evaluated_permission implies (always_allow for allow, always_ask for ask).

    - `session_thread_id: optional string or null`

      When set, this event was cross-posted from a subagent's thread to surface its permission request on the primary thread's stream. Empty on the thread's own events. Informational only: the server routes the matching `user.tool_confirmation` by `tool_use_id`, so clients do not send it back.

  - `BetaManagedAgentsBedrockAgentMCPToolResultEvent object`

    Event representing the result of an MCP tool execution.

    - `type: "agent.mcp_tool_result"`

    - `id: string`

      Unique identifier for this event.

      pattern: ^sevt_(local_)?01[1-9A-HJ-NP-Za-km-z]{22}$

    - `content: array of BetaManagedAgentsTextBlock or BetaManagedAgentsImageBlock or BetaManagedAgentsDocumentBlock or BetaManagedAgentsSearchResultBlock`

      The result content returned by the tool.

      - `BetaManagedAgentsTextBlock object`

        Regular text content.

      - `BetaManagedAgentsImageBlock object`

        Image content specified directly as base64 data or as a reference via a URL.

      - `BetaManagedAgentsDocumentBlock object`

        Document content, either specified directly as base64 data, as text, or as a reference via a URL.

      - `BetaManagedAgentsSearchResultBlock object`

        A block containing a web search result.

    - `is_error: boolean`

      Whether the tool execution resulted in an error.

    - `mcp_tool_use_id: string`

      The id of the `agent.mcp_tool_use` event this result corresponds to.

      pattern: ^sevt_(local_)?01[1-9A-HJ-NP-Za-km-z]{22}$

    - `processed_at: string or null`

      Timestamp when this event was processed. Null while the result is queued.

      format: date-time

  - `BetaManagedAgentsAgentToolUseEvent object`

    Event emitted when the agent invokes a built-in agent tool.

    - `type: "agent.tool_use"`

    - `id: string`

      Unique identifier for this event.

    - `input: map[unknown]`

      Input parameters for the tool call.

    - `name: string`

      Name of the agent tool being used.

    - `processed_at: string`

      Timestamp when this event was processed.

      format: date-time

    - `evaluated_permission: optional BetaManagedAgentsAgentEvaluatedPermission`

      The evaluated permission policy for this tool invocation.

    - `evaluation: optional BetaManagedAgentsAgentToolEvaluation`

      Which resolved permission_policy produced evaluated_permission: always_allow, always_ask, or auto (with the server's per-invocation judgement). Absent only when the server refused the call before any policy applied (for example, the named tool is not enabled in the session); such a refusal has evaluated_permission deny. An event recorded before this field existed reads as the arm its evaluated_permission implies (always_allow for allow, always_ask for ask).

    - `session_thread_id: optional string or null`

      When set, this event was cross-posted from a subagent's thread to surface its permission request on the primary thread's stream. Empty on the thread's own events. Informational only: the server routes the matching `user.tool_confirmation` or `user.tool_result` by `tool_use_id`, so clients do not send it back.

  - `BetaManagedAgentsBedrockAgentToolResultEvent object`

    The result of a tool call that the service ran or ended itself, such as a memory tool call, or a built-in tool call that was interrupted or denied. A call that goes to the sandbox normally gets a `user.tool_result` event instead, even when the sandbox does not start or stops answering. Clients cannot send either event.

    - `type: "agent.tool_result"`

    - `id: string`

      Unique identifier for this event.

      pattern: ^sevt_(local_)?01[1-9A-HJ-NP-Za-km-z]{22}$

    - `content: array of BetaManagedAgentsTextBlock or BetaManagedAgentsImageBlock or BetaManagedAgentsDocumentBlock or BetaManagedAgentsSearchResultBlock`

      The result content returned by the tool.

      - `BetaManagedAgentsTextBlock object`

        Regular text content.

      - `BetaManagedAgentsImageBlock object`

        Image content specified directly as base64 data or as a reference via a URL.

      - `BetaManagedAgentsDocumentBlock object`

        Document content, either specified directly as base64 data, as text, or as a reference via a URL.

      - `BetaManagedAgentsSearchResultBlock object`

        A block containing a web search result.

    - `is_error: boolean`

      Whether the tool execution resulted in an error.

    - `processed_at: string or null`

      Timestamp when this event was processed. Null while the result is queued.

      format: date-time

    - `tool_use_id: string`

      The id of the `agent.tool_use` event this result corresponds to.

      pattern: ^sevt_(local_)?01[1-9A-HJ-NP-Za-km-z]{22}$

  - `BetaManagedAgentsAgentThreadMessageReceivedEvent object`

    Delivery event written to the target thread's input stream when an agent-to-agent message arrives.

    - `type: "agent.thread_message_received"`

    - `id: string`

      Unique identifier for this event.

    - `content: array of BetaManagedAgentsTextBlock or BetaManagedAgentsImageBlock or BetaManagedAgentsDocumentBlock or BetaManagedAgentsRedactedBlock`

      Message content blocks.

      - `BetaManagedAgentsTextBlock object`

        Regular text content.

      - `BetaManagedAgentsImageBlock object`

        Image content specified directly as base64 data or as a reference via a URL.

      - `BetaManagedAgentsDocumentBlock object`

        Document content, either specified directly as base64 data, as text, or as a reference via a URL.

      - `BetaManagedAgentsRedactedBlock object`

        Placeholder for content withheld by Anthropic model policy.

    - `from_session_thread_id: string`

      Public `sthr_` ID of the thread that sent the message.

    - `processed_at: string`

      Timestamp when the message was received.

      format: date-time

    - `from_agent_name: optional string or null`

      Name of the callable agent this message came from. Absent when received from the primary agent.

  - `BetaManagedAgentsAgentThreadMessageSentEvent object`

    Observability event emitted to the sender's output stream when an agent-to-agent message is sent.

    - `type: "agent.thread_message_sent"`

    - `id: string`

      Unique identifier for this event.

    - `content: array of BetaManagedAgentsTextBlock or BetaManagedAgentsImageBlock or BetaManagedAgentsDocumentBlock or BetaManagedAgentsRedactedBlock`

      Message content blocks.

      - `BetaManagedAgentsTextBlock object`

        Regular text content.

      - `BetaManagedAgentsImageBlock object`

        Image content specified directly as base64 data or as a reference via a URL.

      - `BetaManagedAgentsDocumentBlock object`

        Document content, either specified directly as base64 data, as text, or as a reference via a URL.

      - `BetaManagedAgentsRedactedBlock object`

        Placeholder for content withheld by Anthropic model policy.

    - `processed_at: string`

      Timestamp when the message was sent.

      format: date-time

    - `to_session_thread_id: string`

      Public `sthr_` ID of the thread the message was sent to.

    - `to_agent_name: optional string or null`

      Name of the callable agent this message was sent to. Absent when sent to the primary agent.

  - `BetaManagedAgentsAgentThreadContextCompactedEvent object`

    Indicates that context compaction (summarization) occurred during the session.

    - `type: "agent.thread_context_compacted"`

    - `id: string`

      Unique identifier for this event.

    - `processed_at: string`

      Timestamp when compaction was processed.

      format: date-time

  - `BetaManagedAgentsBedrockSessionErrorEvent object`

    An error event indicating a problem occurred during session execution.

    - `type: "session.error"`

    - `id: string`

      Unique identifier for this event.

      pattern: ^sevt_(local_)?01[1-9A-HJ-NP-Za-km-z]{22}$

    - `error: BetaManagedAgentsUnknownErrorObject or BetaManagedAgentsModelOverloadedErrorObject or BetaManagedAgentsModelRateLimitedErrorObject or 11 more`

      - `BetaManagedAgentsUnknownErrorObject object`

        An unknown or unexpected error occurred during session execution. A fallback variant; clients that don't recognize a new error code can match on `retry_status` and `message` alone.

        - `type: "unknown_error"`

        - `message: string`

          Human-readable error description.

        - `retry_status: BetaManagedAgentsRetryStatusRetrying or BetaManagedAgentsRetryStatusExhausted or BetaManagedAgentsRetryStatusTerminal`

          What the client should do next.

          - `BetaManagedAgentsRetryStatusRetrying object`

            The server is retrying automatically. Client should wait; the same error type may fire again as retrying, then once as exhausted when the retry budget runs out.

            - `type: "retrying"`

          - `BetaManagedAgentsRetryStatusExhausted object`

            This turn is dead and the session returns to idle. Client may send a new prompt. User messages that the agent has not yet read stay queued for a later turn. If the session has `async_tools` enabled, it can stay `running` with no time limit. The client can send a new prompt before it goes idle, which can end open tool calls. It can also go idle with `requires_action` if a tool call still waits on the client.

            - `type: "exhausted"`

          - `BetaManagedAgentsRetryStatusTerminal object`

            The session encountered a terminal error and will transition to `terminated` state.

            - `type: "terminal"`

      - `BetaManagedAgentsModelOverloadedErrorObject object`

        The model is currently overloaded. Emitted after automatic retries are exhausted.

        - `type: "model_overloaded_error"`

        - `message: string`

          Human-readable error description.

        - `retry_status: BetaManagedAgentsRetryStatusRetrying or BetaManagedAgentsRetryStatusExhausted or BetaManagedAgentsRetryStatusTerminal`

          What the client should do next.

          - `BetaManagedAgentsRetryStatusRetrying object`

            The server is retrying automatically. Client should wait; the same error type may fire again as retrying, then once as exhausted when the retry budget runs out.

          - `BetaManagedAgentsRetryStatusExhausted object`

            This turn is dead and the session returns to idle. Client may send a new prompt. User messages that the agent has not yet read stay queued for a later turn. If the session has `async_tools` enabled, it can stay `running` with no time limit. The client can send a new prompt before it goes idle, which can end open tool calls. It can also go idle with `requires_action` if a tool call still waits on the client.

          - `BetaManagedAgentsRetryStatusTerminal object`

            The session encountered a terminal error and will transition to `terminated` state.

      - `BetaManagedAgentsModelRateLimitedErrorObject object`

        The model request was rate-limited.

        - `type: "model_rate_limited_error"`

        - `message: string`

          Human-readable error description.

        - `retry_status: BetaManagedAgentsRetryStatusRetrying or BetaManagedAgentsRetryStatusExhausted or BetaManagedAgentsRetryStatusTerminal`

          What the client should do next.

          - `BetaManagedAgentsRetryStatusRetrying object`

            The server is retrying automatically. Client should wait; the same error type may fire again as retrying, then once as exhausted when the retry budget runs out.

          - `BetaManagedAgentsRetryStatusExhausted object`

            This turn is dead and the session returns to idle. Client may send a new prompt. User messages that the agent has not yet read stay queued for a later turn. If the session has `async_tools` enabled, it can stay `running` with no time limit. The client can send a new prompt before it goes idle, which can end open tool calls. It can also go idle with `requires_action` if a tool call still waits on the client.

          - `BetaManagedAgentsRetryStatusTerminal object`

            The session encountered a terminal error and will transition to `terminated` state.

      - `BetaManagedAgentsModelRequestFailedErrorObject object`

        A model request failed for a reason other than overload or rate-limiting.

        - `type: "model_request_failed_error"`

        - `message: string`

          Human-readable error description.

        - `retry_status: BetaManagedAgentsRetryStatusRetrying or BetaManagedAgentsRetryStatusExhausted or BetaManagedAgentsRetryStatusTerminal`

          What the client should do next.

          - `BetaManagedAgentsRetryStatusRetrying object`

            The server is retrying automatically. Client should wait; the same error type may fire again as retrying, then once as exhausted when the retry budget runs out.

          - `BetaManagedAgentsRetryStatusExhausted object`

            This turn is dead and the session returns to idle. Client may send a new prompt. User messages that the agent has not yet read stay queued for a later turn. If the session has `async_tools` enabled, it can stay `running` with no time limit. The client can send a new prompt before it goes idle, which can end open tool calls. It can also go idle with `requires_action` if a tool call still waits on the client.

          - `BetaManagedAgentsRetryStatusTerminal object`

            The session encountered a terminal error and will transition to `terminated` state.

      - `BetaManagedAgentsMCPConnectionFailedErrorObject object`

        Failed to connect to an MCP server.

        - `type: "mcp_connection_failed_error"`

        - `mcp_server_name: string`

          Name of the MCP server that failed to connect.

        - `message: string`

          Human-readable error description.

        - `retry_status: BetaManagedAgentsRetryStatusRetrying or BetaManagedAgentsRetryStatusExhausted or BetaManagedAgentsRetryStatusTerminal`

          What the client should do next.

          - `BetaManagedAgentsRetryStatusRetrying object`

            The server is retrying automatically. Client should wait; the same error type may fire again as retrying, then once as exhausted when the retry budget runs out.

          - `BetaManagedAgentsRetryStatusExhausted object`

            This turn is dead and the session returns to idle. Client may send a new prompt. User messages that the agent has not yet read stay queued for a later turn. If the session has `async_tools` enabled, it can stay `running` with no time limit. The client can send a new prompt before it goes idle, which can end open tool calls. It can also go idle with `requires_action` if a tool call still waits on the client.

          - `BetaManagedAgentsRetryStatusTerminal object`

            The session encountered a terminal error and will transition to `terminated` state.

      - `BetaManagedAgentsMCPAuthenticationFailedErrorObject object`

        Authentication to an MCP server failed.

        - `type: "mcp_authentication_failed_error"`

        - `mcp_server_name: string`

          Name of the MCP server that failed authentication.

        - `message: string`

          Human-readable error description.

        - `retry_status: BetaManagedAgentsRetryStatusRetrying or BetaManagedAgentsRetryStatusExhausted or BetaManagedAgentsRetryStatusTerminal`

          What the client should do next.

          - `BetaManagedAgentsRetryStatusRetrying object`

            The server is retrying automatically. Client should wait; the same error type may fire again as retrying, then once as exhausted when the retry budget runs out.

          - `BetaManagedAgentsRetryStatusExhausted object`

            This turn is dead and the session returns to idle. Client may send a new prompt. User messages that the agent has not yet read stay queued for a later turn. If the session has `async_tools` enabled, it can stay `running` with no time limit. The client can send a new prompt before it goes idle, which can end open tool calls. It can also go idle with `requires_action` if a tool call still waits on the client.

          - `BetaManagedAgentsRetryStatusTerminal object`

            The session encountered a terminal error and will transition to `terminated` state.

      - `BetaManagedAgentsToolUseLimitReachedErrorObject object`

        The turn stopped at one of two limits on tool use, not because a request failed. One limit is on tool-use rounds (one model response that calls tools, plus running those tools, is one round). The other is on model responses in a row that each request a single tool call and are cut off by the model's output or context limit before the call is complete. None of those calls runs. `message` states the limit that applied. The thread goes idle with `stop_reason: retries_exhausted` (a child thread then terminates); the next `user.message` starts a new turn. If the session has `async_tools` enabled, the thread can stay `running` first. It can also go idle with `requires_action`, without terminating, if a tool call still waits on the client.

        - `type: "tool_use_limit_reached_error"`

        - `message: string`

          Human-readable error description.

        - `retry_status: BetaManagedAgentsRetryStatusRetrying or BetaManagedAgentsRetryStatusExhausted or BetaManagedAgentsRetryStatusTerminal`

          What the client should do next.

          - `BetaManagedAgentsRetryStatusRetrying object`

            The server is retrying automatically. Client should wait; the same error type may fire again as retrying, then once as exhausted when the retry budget runs out.

          - `BetaManagedAgentsRetryStatusExhausted object`

            This turn is dead and the session returns to idle. Client may send a new prompt. User messages that the agent has not yet read stay queued for a later turn. If the session has `async_tools` enabled, it can stay `running` with no time limit. The client can send a new prompt before it goes idle, which can end open tool calls. It can also go idle with `requires_action` if a tool call still waits on the client.

          - `BetaManagedAgentsRetryStatusTerminal object`

            The session encountered a terminal error and will transition to `terminated` state.

      - `BetaManagedAgentsCompactionLimitReachedErrorObject object`

        The turn stopped because the context was compacted the maximum number of times in a row without the model producing a message or a tool call, not because a request failed. The thread goes idle with `stop_reason: retries_exhausted` (a child thread then terminates); the next `user.message` starts a new turn. If the session has `async_tools` enabled, the thread can stay `running` first. It can also go idle with `requires_action`, without terminating, if a tool call still waits on the client.

        - `type: "compaction_limit_reached_error"`

        - `message: string`

          Human-readable error description.

        - `retry_status: BetaManagedAgentsRetryStatusRetrying or BetaManagedAgentsRetryStatusExhausted or BetaManagedAgentsRetryStatusTerminal`

          What the client should do next.

          - `BetaManagedAgentsRetryStatusRetrying object`

            The server is retrying automatically. Client should wait; the same error type may fire again as retrying, then once as exhausted when the retry budget runs out.

          - `BetaManagedAgentsRetryStatusExhausted object`

            This turn is dead and the session returns to idle. Client may send a new prompt. User messages that the agent has not yet read stay queued for a later turn. If the session has `async_tools` enabled, it can stay `running` with no time limit. The client can send a new prompt before it goes idle, which can end open tool calls. It can also go idle with `requires_action` if a tool call still waits on the client.

          - `BetaManagedAgentsRetryStatusTerminal object`

            The session encountered a terminal error and will transition to `terminated` state.

      - `BetaManagedAgentsS3AccessDeniedErrorObject object`

        S3 refused the sandbox's execution role, or the bucket does not belong to the account that created the session. No tool runs in the sandbox until it starts successfully.

        - `type: "s3_access_denied_error"`

        - `message: string`

          Human-readable error description.

        - `path: string or null`

          The `mount_path` of the entry that failed. Null when it could not be identified.

        - `retry_status: BetaManagedAgentsRetryStatusRetrying or BetaManagedAgentsRetryStatusExhausted or BetaManagedAgentsRetryStatusTerminal`

          What the client should do next. Always `exhausted`. Fix the cause before trying again. This error can end a running turn with the stop reason `retries_exhausted`. To retry, send a new message, which tries the mounts and copies again. Messages the session already accepted are kept, so do not send them again. If the session is already idle, it keeps its stop reason, and no `session.status_idle` event follows.

          - `BetaManagedAgentsRetryStatusRetrying object`

            The server is retrying automatically. Client should wait; the same error type may fire again as retrying, then once as exhausted when the retry budget runs out.

          - `BetaManagedAgentsRetryStatusExhausted object`

            This turn is dead and the session returns to idle. Client may send a new prompt. User messages that the agent has not yet read stay queued for a later turn. If the session has `async_tools` enabled, it can stay `running` with no time limit. The client can send a new prompt before it goes idle, which can end open tool calls. It can also go idle with `requires_action` if a tool call still waits on the client.

          - `BetaManagedAgentsRetryStatusTerminal object`

            The session encountered a terminal error and will transition to `terminated` state.

      - `BetaManagedAgentsS3NotFoundErrorObject object`

        The bucket of a mount, or the object of a copy, does not exist. No tool runs in the sandbox until it starts successfully.

        - `type: "s3_not_found_error"`

        - `message: string`

          Human-readable error description.

        - `path: string or null`

          The `mount_path` of the entry that failed. Null when it could not be identified.

        - `retry_status: BetaManagedAgentsRetryStatusRetrying or BetaManagedAgentsRetryStatusExhausted or BetaManagedAgentsRetryStatusTerminal`

          What the client should do next. Always `exhausted`. Fix the cause before trying again. This error can end a running turn with the stop reason `retries_exhausted`. To retry, send a new message, which tries the mounts and copies again. Messages the session already accepted are kept, so do not send them again. If the session is already idle, it keeps its stop reason, and no `session.status_idle` event follows.

          - `BetaManagedAgentsRetryStatusRetrying object`

            The server is retrying automatically. Client should wait; the same error type may fire again as retrying, then once as exhausted when the retry budget runs out.

          - `BetaManagedAgentsRetryStatusExhausted object`

            This turn is dead and the session returns to idle. Client may send a new prompt. User messages that the agent has not yet read stay queued for a later turn. If the session has `async_tools` enabled, it can stay `running` with no time limit. The client can send a new prompt before it goes idle, which can end open tool calls. It can also go idle with `requires_action` if a tool call still waits on the client.

          - `BetaManagedAgentsRetryStatusTerminal object`

            The session encountered a terminal error and will transition to `terminated` state.

      - `BetaManagedAgentsS3MountErrorObject object`

        A mount failed, and no more specific error type describes the cause. It can also be sent, with a null `path`, when the sandbox is not ready in time. No tool runs in the sandbox until it starts successfully.

        - `type: "s3_mount_error"`

        - `message: string`

          Human-readable error description.

        - `path: string or null`

          The `mount_path` of the entry that failed. Null when it could not be identified.

        - `retry_status: BetaManagedAgentsRetryStatusRetrying or BetaManagedAgentsRetryStatusExhausted or BetaManagedAgentsRetryStatusTerminal`

          What the client should do next. Always `exhausted`. Fix the cause, if there is one, before trying again. This error can end a running turn with the stop reason `retries_exhausted`. To retry, send a new message, which tries the mounts and copies again. Messages the session already accepted are kept, so do not send them again. If the session is already idle, it keeps its stop reason, and no `session.status_idle` event follows. If the sandbox stopped while a tool call was running and the retry fails too, create a new session.

          - `BetaManagedAgentsRetryStatusRetrying object`

            The server is retrying automatically. Client should wait; the same error type may fire again as retrying, then once as exhausted when the retry budget runs out.

          - `BetaManagedAgentsRetryStatusExhausted object`

            This turn is dead and the session returns to idle. Client may send a new prompt. User messages that the agent has not yet read stay queued for a later turn. If the session has `async_tools` enabled, it can stay `running` with no time limit. The client can send a new prompt before it goes idle, which can end open tool calls. It can also go idle with `requires_action` if a tool call still waits on the client.

          - `BetaManagedAgentsRetryStatusTerminal object`

            The session encountered a terminal error and will transition to `terminated` state.

      - `BetaManagedAgentsS3CopyErrorObject object`

        A copy failed, and no more specific error type describes the cause. An object over the `s3_object` size limits is one such cause. No tool runs in the sandbox until it starts successfully.

        - `type: "s3_copy_error"`

        - `message: string`

          Human-readable error description.

        - `path: string or null`

          The `mount_path` of the entry that failed. Null when it could not be identified.

        - `retry_status: BetaManagedAgentsRetryStatusRetrying or BetaManagedAgentsRetryStatusExhausted or BetaManagedAgentsRetryStatusTerminal`

          What the client should do next. Always `exhausted`. Fix the cause before trying again. This error can end a running turn with the stop reason `retries_exhausted`. To retry, send a new message, which tries the mounts and copies again. Messages the session already accepted are kept, so do not send them again. If the session is already idle, it keeps its stop reason, and no `session.status_idle` event follows.

          - `BetaManagedAgentsRetryStatusRetrying object`

            The server is retrying automatically. Client should wait; the same error type may fire again as retrying, then once as exhausted when the retry budget runs out.

          - `BetaManagedAgentsRetryStatusExhausted object`

            This turn is dead and the session returns to idle. Client may send a new prompt. User messages that the agent has not yet read stay queued for a later turn. If the session has `async_tools` enabled, it can stay `running` with no time limit. The client can send a new prompt before it goes idle, which can end open tool calls. It can also go idle with `requires_action` if a tool call still waits on the client.

          - `BetaManagedAgentsRetryStatusTerminal object`

            The session encountered a terminal error and will transition to `terminated` state.

      - `BetaManagedAgentsMountPathConflictErrorObject object`

        The `mount_path` of an `s3_mount` or `s3_object` is at, above, or under a mount the sandbox already holds. An `s3_object` under storage kept for this session alone, such as AgentCore session storage, is not a conflict. A retry cannot clear the conflict: create a new session with another path, or change the sandbox.

        - `type: "mount_path_conflict_error"`

        - `message: string`

          Human-readable error description.

        - `path: string or null`

          The `mount_path` of the entry that failed. Null when it could not be identified.

        - `retry_status: BetaManagedAgentsRetryStatusRetrying or BetaManagedAgentsRetryStatusExhausted or BetaManagedAgentsRetryStatusTerminal`

          What the client should do next. Always `exhausted`. Create a new session with another path, or change the sandbox. This error can end a running turn with the stop reason `retries_exhausted`. If the session is already idle, it keeps its stop reason, and no `session.status_idle` event follows.

          - `BetaManagedAgentsRetryStatusRetrying object`

            The server is retrying automatically. Client should wait; the same error type may fire again as retrying, then once as exhausted when the retry budget runs out.

          - `BetaManagedAgentsRetryStatusExhausted object`

            This turn is dead and the session returns to idle. Client may send a new prompt. User messages that the agent has not yet read stay queued for a later turn. If the session has `async_tools` enabled, it can stay `running` with no time limit. The client can send a new prompt before it goes idle, which can end open tool calls. It can also go idle with `requires_action` if a tool call still waits on the client.

          - `BetaManagedAgentsRetryStatusTerminal object`

            The session encountered a terminal error and will transition to `terminated` state.

      - `BetaManagedAgentsWorkingDirectoryErrorObject object`

        `working_directory` does not exist, and the user the session's tools run as may not create it. A retry cannot clear it: create a new session with another path, or change the sandbox.

        - `type: "working_directory_error"`

        - `message: string`

          Human-readable error description.

        - `path: string or null`

          The session's `working_directory`. Null when it could not be identified.

        - `retry_status: BetaManagedAgentsRetryStatusRetrying or BetaManagedAgentsRetryStatusExhausted or BetaManagedAgentsRetryStatusTerminal`

          What the client should do next. Always `exhausted`. Create a new session with another path, or change the sandbox. This error can end a running turn with the stop reason `retries_exhausted`. If the session is already idle, it keeps its stop reason, and no `session.status_idle` event follows.

          - `BetaManagedAgentsRetryStatusRetrying object`

            The server is retrying automatically. Client should wait; the same error type may fire again as retrying, then once as exhausted when the retry budget runs out.

          - `BetaManagedAgentsRetryStatusExhausted object`

            This turn is dead and the session returns to idle. Client may send a new prompt. User messages that the agent has not yet read stay queued for a later turn. If the session has `async_tools` enabled, it can stay `running` with no time limit. The client can send a new prompt before it goes idle, which can end open tool calls. It can also go idle with `requires_action` if a tool call still waits on the client.

          - `BetaManagedAgentsRetryStatusTerminal object`

            The session encountered a terminal error and will transition to `terminated` state.

    - `processed_at: string`

      Timestamp when the error occurred.

      format: date-time

  - `BetaManagedAgentsSessionStatusRescheduledEvent object`

    Indicates the session is recovering from an error state and is rescheduled for execution.

    - `type: "session.status_rescheduled"`

    - `id: string`

      Unique identifier for this event.

    - `processed_at: string`

      Timestamp of status change.

      format: date-time

  - `BetaManagedAgentsSessionStatusRunningEvent object`

    Indicates the session is actively running and the agent is working.

    - `type: "session.status_running"`

    - `id: string`

      Unique identifier for this event.

    - `processed_at: string`

      Timestamp of status change.

      format: date-time

  - `BetaManagedAgentsSessionStatusIdleEvent object`

    Indicates the agent has paused and is awaiting user input.

    - `type: "session.status_idle"`

    - `id: string`

      Unique identifier for this event.

    - `processed_at: string`

      Timestamp of status change.

      format: date-time

    - `stop_details: BetaManagedAgentsSessionRefusalStopDetails or null`

      Structured information about why the session stopped. `null` when there is nothing more to report.

      - `type: "refusal"`

      - `category: "cyber" or "bio" or "frontier_llm" or 3 more or null`

        The policy category that triggered the refusal, or `null` when there is no named category. New values can be added over time.

        - `"cyber"`

        - `"bio"`

        - `"frontier_llm"`

        - `"reasoning_extraction"`

        - `"general_harms"`

        - `"cryptanalysis"`

      - `explanation: string or null`

        Human-readable explanation of the refusal, or `null` when none is available. The wording can change, so do not parse it.

    - `stop_reason: BetaManagedAgentsSessionEndTurn or BetaManagedAgentsSessionRequiresAction or BetaManagedAgentsSessionRetriesExhausted or 2 more`

      - `BetaManagedAgentsSessionEndTurn object`

        The agent completed its turn naturally and is ready for the next user message.

        - `type: "end_turn"`

      - `BetaManagedAgentsSessionRequiresAction object`

        The agent is idle waiting on one or more blocking user-input events (tool confirmation, custom tool result, etc.). Resolving all of them transitions the session back to running. If the session has `async_tools` enabled, it can also go back to running after some of them are resolved, after an accepted `user.message`, or with no input from the client.

        - `type: "requires_action"`

        - `event_ids: array of string`

          The ids of events the agent is blocked on. Resolving fewer than all re-emits `session.status_idle` with the remainder. If the session has `async_tools` enabled, it can go to `running` first, and the next idle event can list other ids. Several idle events can list the same id, so execute each call only once.

      - `BetaManagedAgentsSessionRetriesExhausted object`

        The turn ended because repeated errors exhausted the retry budget or an error escalated to `retry_status: 'exhausted'`.

        - `type: "retries_exhausted"`

      - `BetaManagedAgentsSessionBudgetReached object`

        The agent stopped because the session's tracked list cost reached its budget, or because its usage includes a model with no list price (which the budget cannot measure). Raise the budget to continue — or, if raising is rejected because a model has no list price, remove the budget.

        - `type: "budget_reached"`

      - `BetaManagedAgentsSessionRefusal object`

        The turn ended because the model's response was refused, for example by a safety classifier.

        - `type: "refusal"`

  - `BetaManagedAgentsSessionStatusTerminatedEvent object`

    Indicates the session has terminated, either due to an error or completion.

    - `type: "session.status_terminated"`

    - `id: string`

      Unique identifier for this event.

    - `processed_at: string`

      Timestamp of status change.

      format: date-time

  - `BetaManagedAgentsSessionThreadCreatedEvent object`

    Emitted when a child thread is created. Written to the parent thread's output stream so clients observing the session see child creation.

    - `type: "session.thread_created"`

    - `id: string`

      Unique identifier for this event.

    - `agent_name: string`

      Name of the callable agent the thread runs.

    - `processed_at: string`

      Timestamp when the thread was created.

      format: date-time

    - `session_thread_id: string`

      Public `sthr_` ID of the newly created thread.

    - `workflow_run_id: string or null`

      Identifier of the workflow run that created the thread, or `null` for any other thread.

  - `BetaManagedAgentsSessionThreadStatusRunningEvent object`

    A session thread has begun executing. Emitted on the thread's own stream and cross-posted to the primary stream for child threads.

    - `type: "session.thread_status_running"`

    - `id: string`

      Unique identifier for this event.

    - `agent_name: string`

      Name of the agent the thread runs.

    - `processed_at: string`

      Timestamp of the status transition.

      format: date-time

    - `session_thread_id: string`

      Public sthr_ ID of the thread that started running.

  - `BetaManagedAgentsSessionThreadStatusIdleEvent object`

    A session thread has yielded and is awaiting input. Emitted on the thread's own stream and cross-posted to the primary stream for child threads.

    - `type: "session.thread_status_idle"`

    - `id: string`

      Unique identifier for this event.

    - `agent_name: string`

      Name of the agent the thread runs.

    - `processed_at: string`

      Timestamp of the status transition.

      format: date-time

    - `session_thread_id: string`

      Public sthr_ ID of the thread that went idle.

    - `stop_details: BetaManagedAgentsSessionRefusalStopDetails or null`

      Structured information about why the thread stopped. `null` when there is nothing more to report.

    - `stop_reason: BetaManagedAgentsSessionEndTurn or BetaManagedAgentsSessionRequiresAction or BetaManagedAgentsSessionRetriesExhausted or 2 more`

      - `BetaManagedAgentsSessionEndTurn object`

        The agent completed its turn naturally and is ready for the next user message.

      - `BetaManagedAgentsSessionRequiresAction object`

        The agent is idle waiting on one or more blocking user-input events (tool confirmation, custom tool result, etc.). Resolving all of them transitions the session back to running. If the session has `async_tools` enabled, it can also go back to running after some of them are resolved, after an accepted `user.message`, or with no input from the client.

      - `BetaManagedAgentsSessionRetriesExhausted object`

        The turn ended because repeated errors exhausted the retry budget or an error escalated to `retry_status: 'exhausted'`.

      - `BetaManagedAgentsSessionBudgetReached object`

        The agent stopped because the session's tracked list cost reached its budget, or because its usage includes a model with no list price (which the budget cannot measure). Raise the budget to continue — or, if raising is rejected because a model has no list price, remove the budget.

      - `BetaManagedAgentsSessionRefusal object`

        The turn ended because the model's response was refused, for example by a safety classifier.

  - `BetaManagedAgentsSessionThreadStatusTerminatedEvent object`

    A session thread has terminated and will accept no further input. Emitted on the thread's own stream and cross-posted to the primary stream for child threads.

    - `type: "session.thread_status_terminated"`

    - `id: string`

      Unique identifier for this event.

    - `agent_name: string`

      Name of the agent the thread runs.

    - `processed_at: string`

      Timestamp of the status transition.

      format: date-time

    - `session_thread_id: string`

      Public sthr_ ID of the thread that terminated.

  - `BetaManagedAgentsSessionThreadStatusRescheduledEvent object`

    A session thread hit a transient error and is retrying automatically. Emitted on the thread's own stream and cross-posted to the primary stream for child threads.

    - `type: "session.thread_status_rescheduled"`

    - `id: string`

      Unique identifier for this event.

    - `agent_name: string`

      Name of the agent the thread runs.

    - `processed_at: string`

      Timestamp of the status transition.

      format: date-time

    - `session_thread_id: string`

      Public sthr_ ID of the thread that is retrying.

  - `BetaManagedAgentsBedrockSessionUpdatedEvent object`

    Emitted when a session update changed at least one field. The new configuration applies from the next turn.

    - `type: "session.updated"`

    - `id: string`

      Unique identifier for this event.

      pattern: ^sevt_(local_)?01[1-9A-HJ-NP-Za-km-z]{22}$

    - `processed_at: string`

      Timestamp when the update was applied.

      format: date-time

    - `sent_by: BetaManagedAgentsCallerIdentity or null`

      The caller that made the update. Null when none was recorded.

    - `agent: optional BetaManagedAgentsBedrockSessionAgent`

      The session's effective agent configuration after the update. Present only when the update changed `agent` (tools or mcp_servers); when present it is the full materialised snapshot, not a diff.

      - `type: "agent"`

      - `id: string`

        Unique identifier of the agent.

      - `description: string or null`

        Description of what the agent does. Null if unset.

      - `mcp_servers: array of BetaManagedAgentsGatewayMCPServer`

        MCP servers the agent connects to.

        - `BetaManagedAgentsAWSAgentCoreGatewayMCPServer object`

          MCP server connection through an Amazon Bedrock AgentCore gateway as returned in API responses.

          - `type: "aws_agentcore_gateway"`

          - `gateway_arn: string`

            ARN of the gateway.

          - `name: string`

            Unique name of this server, referenced by mcp_toolset configurations.

      - `model: BetaManagedAgentsModelConfig`

        Model the agent uses.

        - `id: BetaManagedAgentsModel`

          The model that will power your agent.

          See [models](https://docs.anthropic.com/en/docs/models-overview) for additional details and options.

          - `"claude-opus-5-6"`

            Powerful intelligence for coding, knowledge work, and long-running agents

          - `"claude-sonnet-5-6"`

            Efficient model for coding and agents

          - `"claude-fable-5-2"`

            Built for the most ambitious work in coding, enterprise workflows, and the sciences

          - `"claude-haiku-5-5"`

            Fastest model for high-volume, real-time tasks

          - `"claude-sonnet-5-5"`

            Efficient model for coding and agents

          - `"claude-opus-5-5"`

            Powerful intelligence for coding, knowledge work, and long-running agents

          - `"claude-fable-5-1"`

            Frontier intelligence for ambitious tasks across coding, scientific discovery, and enterprise workflows

          - `"claude-sonnet-5"`

            Efficient model for coding and agents

          - `"claude-fable-5"`

            Next generation of intelligence for the hardest knowledge work and coding problems

          - `"claude-opus-5"`

            Powerful intelligence for long-running agents and coding

          - `"claude-opus-4-8"`

            Powerful intelligence for long-running agents and coding

          - `"claude-opus-4-7"`

            Powerful intelligence for long-running agents and coding

          - `"claude-opus-4-6"`

            Powerful intelligence for long-running agents and coding

          - `"claude-sonnet-4-6"`

            Best combination of speed and intelligence

          - `"claude-haiku-4-5"`

          - `"claude-haiku-4-5-20251001"`

          - `"claude-opus-4-5"`

            **Deprecated**: Will reach end-of-life on January 22, 2027. Please migrate to claude-opus-5-5. Visit https://docs.anthropic.com/en/docs/resources/model-deprecations for more information.

            Powerful intelligence for long-running agents and coding

          - `"claude-opus-4-5-20251101"`

            **Deprecated**: Will reach end-of-life on January 22, 2027. Please migrate to claude-opus-5-5. Visit https://docs.anthropic.com/en/docs/resources/model-deprecations for more information.

            Powerful intelligence for long-running agents and coding

          - `string`

        - `effort: optional BetaManagedAgentsEffortLow or BetaManagedAgentsEffortMedium or BetaManagedAgentsEffortHigh or 2 more`

          How hard Claude works on each inference call. One of `low`, `medium`, `high`, `xhigh`, `max`. Always present; resolved to the per-model default at save time when not supplied.

          - `BetaManagedAgentsEffortLow object`

            Low effort. Favors latency over reasoning depth.

            - `type: "low"`

          - `BetaManagedAgentsEffortMedium object`

            Medium effort. Balances latency and reasoning depth.

            - `type: "medium"`

          - `BetaManagedAgentsEffortHigh object`

            High effort. Favors reasoning depth.

            - `type: "high"`

          - `BetaManagedAgentsEffortXHigh object`

            Extra-high effort. Not all models accept this level.

            - `type: "xhigh"`

          - `BetaManagedAgentsEffortMax object`

            Maximum effort. Favors reasoning depth over latency.

            - `type: "max"`

        - `inference_geo: optional string`

          Geographic region for model inference. When unset, requests fall through to the workspace's default_inference_geo.

        - `speed: optional "standard" or "fast"`

          Inference speed mode. `fast` provides significantly faster output token generation at premium pricing. Defaults to `standard`. Not all models support `fast`; invalid combinations are rejected at create time.

          - `"standard"`

          - `"fast"`

      - `multiagent: BetaManagedAgentsBedrockSessionMultiagent or null`

        Resolved multiagent orchestration configuration. Null when the agent is single-threaded.

        - `BetaManagedAgentsBedrockSessionMultiagentCoordinator object`

          Resolved coordinator topology with full agent definitions for each roster member.

          - `type: "coordinator"`

          - `agents: array of BetaManagedAgentsBedrockSessionRosterEntry`

            Full `agent` definitions the coordinator may spawn as session threads.

            - `BetaManagedAgentsBedrockSessionThreadAgent object`

              Resolved `agent` definition for a single `session_thread` on Amazon Bedrock. Snapshot of the agent at thread creation time. The multiagent roster is not repeated here; read it from the session's `agent`.

              - `type: "agent"`

              - `id: string`

                Unique identifier of the agent.

              - `description: string or null`

                Description of what the agent does. Null if unset.

              - `mcp_servers: array of BetaManagedAgentsGatewayMCPServer`

                MCP servers the agent connects to.

                - `BetaManagedAgentsAWSAgentCoreGatewayMCPServer object`

                  MCP server connection through an Amazon Bedrock AgentCore gateway as returned in API responses.

              - `model: BetaManagedAgentsModelConfig`

                Model the agent uses.

              - `name: string`

                Human-readable name of the agent.

              - `skills: array of BetaManagedAgentsSandboxSkill`

                Folders of skills available to the agent, with `{session_id}` filled in.

                - `BetaManagedAgentsSandboxPathSkill object`

                  A folder in the session's sandbox that contains skills, as returned in API responses.

                  - `type: "sandbox_path"`

                  - `path: string`

                    Absolute path of the folder.

                - `BetaManagedAgentsS3MountSkill object`

                  An S3 folder that contains skills, as returned in API responses.

                  - `type: "s3_mount"`

                  - `mount_path: string`

                    Where the folder is mounted in the sandbox.

                  - `region: string`

                    AWS Region of the bucket.

                  - `s3_uri: string`

                    The S3 folder, with exactly one trailing `/`. `{session_id}` is returned as written.

              - `system: string or null`

                System prompt. Null if unset.

              - `tools: array of BetaManagedAgentsBedrockAgentTool`

                Tool configurations available to the agent.

                - `BetaManagedAgentsAgentToolset20260401 object`

                  - `type: "agent_toolset_20260401"`

                  - `configs: array of BetaManagedAgentsAgentToolConfig`

                    - `BetaManagedAgentsBashToolConfig object`

                      Configuration for the bash tool.

                      - `type: "bash"`

                      - `enabled: boolean`

                      - `name: "bash"`

                      - `permission_policy: BetaManagedAgentsAlwaysAllowPolicy or BetaManagedAgentsAlwaysAskPolicy or BetaManagedAgentsAutoPolicy`

                        Permission policy for tool execution.

                        - `BetaManagedAgentsAlwaysAllowPolicy object`

                          Tool calls are automatically approved without user confirmation.

                          - `type: "always_allow"`

                        - `BetaManagedAgentsAlwaysAskPolicy object`

                          Tool calls require user confirmation before execution.

                          - `type: "always_ask"`

                        - `BetaManagedAgentsAutoPolicy object`

                          The server decides each tool call individually: it judges, from the tool, its input, and the session content so far, whether the call is safe to execute or high-risk, and evaluates it to allow when judged safe and to deny when judged high-risk. A call the server cannot reach a judgement on evaluates to ask, or for some causes to deny, for example when the organization is out of credits or has reached a spend limit.

                          - `type: "auto"`

                    - `BetaManagedAgentsEditToolConfig object`

                      Configuration for the edit tool.

                      - `type: "edit"`

                      - `enabled: boolean`

                      - `name: "edit"`

                      - `permission_policy: BetaManagedAgentsAlwaysAllowPolicy or BetaManagedAgentsAlwaysAskPolicy or BetaManagedAgentsAutoPolicy`

                        Permission policy for tool execution.

                        - `BetaManagedAgentsAlwaysAllowPolicy object`

                          Tool calls are automatically approved without user confirmation.

                        - `BetaManagedAgentsAlwaysAskPolicy object`

                          Tool calls require user confirmation before execution.

                        - `BetaManagedAgentsAutoPolicy object`

                          The server decides each tool call individually: it judges, from the tool, its input, and the session content so far, whether the call is safe to execute or high-risk, and evaluates it to allow when judged safe and to deny when judged high-risk. A call the server cannot reach a judgement on evaluates to ask, or for some causes to deny, for example when the organization is out of credits or has reached a spend limit.

                    - `BetaManagedAgentsReadToolConfig object`

                      Configuration for the read tool.

                      - `type: "read"`

                      - `enabled: boolean`

                      - `name: "read"`

                      - `permission_policy: BetaManagedAgentsAlwaysAllowPolicy or BetaManagedAgentsAlwaysAskPolicy or BetaManagedAgentsAutoPolicy`

                        Permission policy for tool execution.

                        - `BetaManagedAgentsAlwaysAllowPolicy object`

                          Tool calls are automatically approved without user confirmation.

                        - `BetaManagedAgentsAlwaysAskPolicy object`

                          Tool calls require user confirmation before execution.

                        - `BetaManagedAgentsAutoPolicy object`

                          The server decides each tool call individually: it judges, from the tool, its input, and the session content so far, whether the call is safe to execute or high-risk, and evaluates it to allow when judged safe and to deny when judged high-risk. A call the server cannot reach a judgement on evaluates to ask, or for some causes to deny, for example when the organization is out of credits or has reached a spend limit.

                    - `BetaManagedAgentsWriteToolConfig object`

                      Configuration for the write tool.

                      - `type: "write"`

                      - `enabled: boolean`

                      - `name: "write"`

                      - `permission_policy: BetaManagedAgentsAlwaysAllowPolicy or BetaManagedAgentsAlwaysAskPolicy or BetaManagedAgentsAutoPolicy`

                        Permission policy for tool execution.

                        - `BetaManagedAgentsAlwaysAllowPolicy object`

                          Tool calls are automatically approved without user confirmation.

                        - `BetaManagedAgentsAlwaysAskPolicy object`

                          Tool calls require user confirmation before execution.

                        - `BetaManagedAgentsAutoPolicy object`

                          The server decides each tool call individually: it judges, from the tool, its input, and the session content so far, whether the call is safe to execute or high-risk, and evaluates it to allow when judged safe and to deny when judged high-risk. A call the server cannot reach a judgement on evaluates to ask, or for some causes to deny, for example when the organization is out of credits or has reached a spend limit.

                    - `BetaManagedAgentsGlobToolConfig object`

                      Configuration for the glob tool.

                      - `type: "glob"`

                      - `enabled: boolean`

                      - `name: "glob"`

                      - `permission_policy: BetaManagedAgentsAlwaysAllowPolicy or BetaManagedAgentsAlwaysAskPolicy or BetaManagedAgentsAutoPolicy`

                        Permission policy for tool execution.

                        - `BetaManagedAgentsAlwaysAllowPolicy object`

                          Tool calls are automatically approved without user confirmation.

                        - `BetaManagedAgentsAlwaysAskPolicy object`

                          Tool calls require user confirmation before execution.

                        - `BetaManagedAgentsAutoPolicy object`

                          The server decides each tool call individually: it judges, from the tool, its input, and the session content so far, whether the call is safe to execute or high-risk, and evaluates it to allow when judged safe and to deny when judged high-risk. A call the server cannot reach a judgement on evaluates to ask, or for some causes to deny, for example when the organization is out of credits or has reached a spend limit.

                    - `BetaManagedAgentsGrepToolConfig object`

                      Configuration for the grep tool.

                      - `type: "grep"`

                      - `enabled: boolean`

                      - `name: "grep"`

                      - `permission_policy: BetaManagedAgentsAlwaysAllowPolicy or BetaManagedAgentsAlwaysAskPolicy or BetaManagedAgentsAutoPolicy`

                        Permission policy for tool execution.

                        - `BetaManagedAgentsAlwaysAllowPolicy object`

                          Tool calls are automatically approved without user confirmation.

                        - `BetaManagedAgentsAlwaysAskPolicy object`

                          Tool calls require user confirmation before execution.

                        - `BetaManagedAgentsAutoPolicy object`

                          The server decides each tool call individually: it judges, from the tool, its input, and the session content so far, whether the call is safe to execute or high-risk, and evaluates it to allow when judged safe and to deny when judged high-risk. A call the server cannot reach a judgement on evaluates to ask, or for some causes to deny, for example when the organization is out of credits or has reached a spend limit.

                    - `BetaManagedAgentsWebFetchToolConfig object`

                      Configuration for the web_fetch tool.

                      - `type: "web_fetch"`

                      - `enabled: boolean`

                      - `name: "web_fetch"`

                      - `permission_policy: BetaManagedAgentsAlwaysAllowPolicy or BetaManagedAgentsAlwaysAskPolicy or BetaManagedAgentsAutoPolicy`

                        Permission policy for tool execution.

                        - `BetaManagedAgentsAlwaysAllowPolicy object`

                          Tool calls are automatically approved without user confirmation.

                        - `BetaManagedAgentsAlwaysAskPolicy object`

                          Tool calls require user confirmation before execution.

                        - `BetaManagedAgentsAutoPolicy object`

                          The server decides each tool call individually: it judges, from the tool, its input, and the session content so far, whether the call is safe to execute or high-risk, and evaluates it to allow when judged safe and to deny when judged high-risk. A call the server cannot reach a judgement on evaluates to ask, or for some causes to deny, for example when the organization is out of credits or has reached a spend limit.

                      - `url_sources: BetaManagedAgentsWebFetchURLSources or null`

                        Which sources contribute URLs the tool may fetch, always in the object form. Null when not set, which allows every source.

                        - `client_tool_results: BetaManagedAgentsWebFetchURLSourceToolFilter or null`

                          Which custom tools' results contribute URLs that may be fetched. Null when not set, which allows every custom tool's results.

                          - `BetaManagedAgentsWebFetchURLSourceAll object`

                            Every URL from this source may be fetched. This is the default.

                            - `type: "all"`

                          - `BetaManagedAgentsWebFetchURLSourceNone object`

                            This source contributes no URLs that may be fetched.

                            - `type: "none"`

                          - `BetaManagedAgentsWebFetchURLSourceOnly object`

                            Only the named tools' results contribute URLs that may be fetched.

                            - `type: "only"`

                            - `tools: array of BetaManagedAgentsWebFetchURLSourceToolReference`

                              The tools whose results contribute. Between 1 and 128 entries, each with a different name. An empty list is rejected; use "none" to allow no tool's results.

                              - `type: "tool_reference"`

                                Must be "tool_reference".

                              - `name: string`

                                Name of the tool. Compared exactly, so upper and lower case letters are different.

                                minLength: 1, maxLength: 128

                          - `BetaManagedAgentsWebFetchURLSourceExcept object`

                            Every tool's results contribute URLs that may be fetched, except the named tools' results.

                            - `type: "except"`

                            - `tools: array of BetaManagedAgentsWebFetchURLSourceToolReference`

                              The tools whose results do not contribute. Between 1 and 128 entries, each with a different name. An empty list is rejected; use "all" to leave out no tool's results.

                              - `type: "tool_reference"`

                                Must be "tool_reference".

                              - `name: string`

                                Name of the tool. Compared exactly, so upper and lower case letters are different.

                                minLength: 1, maxLength: 128

                        - `server_tool_results: BetaManagedAgentsWebFetchURLSourceToolFilter or null`

                          Which of the web_search and web_fetch tools' results contribute URLs that may be fetched. Null when not set, which allows both.

                        - `user_input: BetaManagedAgentsWebFetchURLSourceUserInput or null`

                          Whether URLs in the text of user messages may be fetched. Null when not set, which allows them.

                          - `BetaManagedAgentsWebFetchURLSourceAll object`

                            Every URL from this source may be fetched. This is the default.

                          - `BetaManagedAgentsWebFetchURLSourceNone object`

                            This source contributes no URLs that may be fetched.

                      - `allowed_domains: optional array of string`

                      - `blocked_domains: optional array of string`

                      - `max_content_tokens: optional number or null`

                        format: int32

                    - `BetaManagedAgentsWebSearchToolConfig object`

                      Configuration for the web_search tool.

                      - `type: "web_search"`

                      - `enabled: boolean`

                      - `name: "web_search"`

                      - `permission_policy: BetaManagedAgentsAlwaysAllowPolicy or BetaManagedAgentsAlwaysAskPolicy or BetaManagedAgentsAutoPolicy`

                        Permission policy for tool execution.

                        - `BetaManagedAgentsAlwaysAllowPolicy object`

                          Tool calls are automatically approved without user confirmation.

                        - `BetaManagedAgentsAlwaysAskPolicy object`

                          Tool calls require user confirmation before execution.

                        - `BetaManagedAgentsAutoPolicy object`

                          The server decides each tool call individually: it judges, from the tool, its input, and the session content so far, whether the call is safe to execute or high-risk, and evaluates it to allow when judged safe and to deny when judged high-risk. A call the server cannot reach a judgement on evaluates to ask, or for some causes to deny, for example when the organization is out of credits or has reached a spend limit.

                      - `allowed_domains: optional array of string`

                      - `blocked_domains: optional array of string`

                      - `user_location: optional BetaManagedAgentsUserLocation or null`

                        Approximate user location for search result localization.

                        - `type: "approximate"`

                          Location precision. Only "approximate" is supported.

                        - `city: optional string or null`

                          City name.

                          minLength: 1, maxLength: 255

                        - `country: optional string or null`

                          Two-letter ISO 3166-1 country code, uppercase.

                          pattern: ^[A-Z]{2}$

                        - `region: optional string or null`

                          Region or state name.

                          minLength: 1, maxLength: 255

                        - `timezone: optional string or null`

                          IANA timezone identifier, e.g. "America/Los_Angeles".

                          minLength: 1, maxLength: 255

                  - `default_config: BetaManagedAgentsAgentToolsetDefaultConfig`

                    Resolved default configuration for agent tools.

                    - `enabled: boolean`

                    - `permission_policy: BetaManagedAgentsAlwaysAllowPolicy or BetaManagedAgentsAlwaysAskPolicy or BetaManagedAgentsAutoPolicy`

                      Permission policy for tool execution.

                      - `BetaManagedAgentsAlwaysAllowPolicy object`

                        Tool calls are automatically approved without user confirmation.

                      - `BetaManagedAgentsAlwaysAskPolicy object`

                        Tool calls require user confirmation before execution.

                      - `BetaManagedAgentsAutoPolicy object`

                        The server decides each tool call individually: it judges, from the tool, its input, and the session content so far, whether the call is safe to execute or high-risk, and evaluates it to allow when judged safe and to deny when judged high-risk. A call the server cannot reach a judgement on evaluates to ask, or for some causes to deny, for example when the organization is out of credits or has reached a spend limit.

                - `BetaManagedAgentsMCPToolset object`

                  - `type: "mcp_toolset"`

                  - `configs: array of BetaManagedAgentsMCPToolConfig`

                    - `enabled: boolean`

                    - `name: string`

                    - `permission_policy: BetaManagedAgentsAlwaysAllowPolicy or BetaManagedAgentsAlwaysAskPolicy or BetaManagedAgentsAutoPolicy`

                      Permission policy for tool execution.

                      - `BetaManagedAgentsAlwaysAllowPolicy object`

                        Tool calls are automatically approved without user confirmation.

                      - `BetaManagedAgentsAlwaysAskPolicy object`

                        Tool calls require user confirmation before execution.

                      - `BetaManagedAgentsAutoPolicy object`

                        The server decides each tool call individually: it judges, from the tool, its input, and the session content so far, whether the call is safe to execute or high-risk, and evaluates it to allow when judged safe and to deny when judged high-risk. A call the server cannot reach a judgement on evaluates to ask, or for some causes to deny, for example when the organization is out of credits or has reached a spend limit.

                  - `default_config: BetaManagedAgentsMCPToolsetDefaultConfig`

                    Resolved default configuration for all tools from an MCP server.

                    - `enabled: boolean`

                    - `permission_policy: BetaManagedAgentsAlwaysAllowPolicy or BetaManagedAgentsAlwaysAskPolicy or BetaManagedAgentsAutoPolicy`

                      Permission policy for tool execution.

                      - `BetaManagedAgentsAlwaysAllowPolicy object`

                        Tool calls are automatically approved without user confirmation.

                      - `BetaManagedAgentsAlwaysAskPolicy object`

                        Tool calls require user confirmation before execution.

                      - `BetaManagedAgentsAutoPolicy object`

                        The server decides each tool call individually: it judges, from the tool, its input, and the session content so far, whether the call is safe to execute or high-risk, and evaluates it to allow when judged safe and to deny when judged high-risk. A call the server cannot reach a judgement on evaluates to ask, or for some causes to deny, for example when the organization is out of credits or has reached a spend limit.

                  - `mcp_server_name: string`

                - `BetaManagedAgentsCustomTool object`

                  A custom tool as returned in API responses.

                  - `type: "custom"`

                  - `description: string`

                  - `input_schema: BetaManagedAgentsCustomToolInputSchema`

                    JSON Schema for custom tool input parameters.

                    - `type: "object"`

                    - `properties: optional map[unknown] or null`

                    - `required: optional array of string or null`

                  - `name: string`

                  - `permission_policy: optional BetaManagedAgentsAlwaysAllowPolicy or BetaManagedAgentsAlwaysAskPolicy or BetaManagedAgentsAutoPolicy`

                    Permission policy for this tool. Can be absent when none was set, which means always_allow.

                    - `BetaManagedAgentsAlwaysAllowPolicy object`

                      Tool calls are automatically approved without user confirmation.

                    - `BetaManagedAgentsAlwaysAskPolicy object`

                      Tool calls require user confirmation before execution.

                    - `BetaManagedAgentsAutoPolicy object`

                      The server decides each tool call individually: it judges, from the tool, its input, and the session content so far, whether the call is safe to execute or high-risk, and evaluates it to allow when judged safe and to deny when judged high-risk. A call the server cannot reach a judgement on evaluates to ask, or for some causes to deny, for example when the organization is out of credits or has reached a spend limit.

                - `BetaManagedAgentsMemoryToolset20261030 object`

                  The memory toolset of an agent, with every default filled in.

                  - `type: "memory_toolset_20261030"`

                  - `configs: array of BetaManagedAgentsMemoryToolConfig`

                    The entries the request sent, in its order. Empty if it sent none.

                    - `type: BetaManagedAgentsMemoryToolName`

                      The same value as `name`.

                      - `"memory_list"`

                      - `"memory_read"`

                      - `"memory_search"`

                      - `"memory_write"`

                      - `"memory_str_replace"`

                      - `"memory_append"`

                      - `"memory_delete"`

                    - `enabled: boolean`

                    - `name: BetaManagedAgentsMemoryToolName`

                      Memory tool identifier. `memory_list`, `memory_read` and `memory_search` read. `memory_write`, `memory_str_replace`, `memory_append` and `memory_delete` write.

                    - `permission_policy: BetaManagedAgentsAlwaysAllowPolicy or BetaManagedAgentsAlwaysAskPolicy or BetaManagedAgentsAutoPolicy`

                      Permission policy for tool execution.

                      - `BetaManagedAgentsAlwaysAllowPolicy object`

                        Tool calls are automatically approved without user confirmation.

                      - `BetaManagedAgentsAlwaysAskPolicy object`

                        Tool calls require user confirmation before execution.

                      - `BetaManagedAgentsAutoPolicy object`

                        The server decides each tool call individually: it judges, from the tool, its input, and the session content so far, whether the call is safe to execute or high-risk, and evaluates it to allow when judged safe and to deny when judged high-risk. A call the server cannot reach a judgement on evaluates to ask, or for some causes to deny, for example when the organization is out of credits or has reached a spend limit.

                  - `default_config: BetaManagedAgentsAgentToolsetDefaultConfig`

                    Resolved default configuration for agent tools.

              - `version: number`

                Version of the agent the snapshot was taken from.

                format: int32

      - `name: string`

        Human-readable name of the agent.

      - `skills: array of BetaManagedAgentsSandboxSkill`

        Folders of skills available to the agent, with `{session_id}` filled in.

        - `BetaManagedAgentsSandboxPathSkill object`

          A folder in the session's sandbox that contains skills, as returned in API responses.

        - `BetaManagedAgentsS3MountSkill object`

          An S3 folder that contains skills, as returned in API responses.

      - `system: string or null`

        System prompt. Null if unset.

      - `tools: array of BetaManagedAgentsBedrockAgentTool`

        Tool configurations available to the agent.

        - `BetaManagedAgentsAgentToolset20260401 object`

        - `BetaManagedAgentsMCPToolset object`

        - `BetaManagedAgentsCustomTool object`

          A custom tool as returned in API responses.

        - `BetaManagedAgentsMemoryToolset20261030 object`

          The memory toolset of an agent, with every default filled in.

      - `version: number`

        Version of the agent the session was created from.

        format: int32

    - `budget: optional BetaManagedAgentsBudgetLimit or null`

      The session's budget after the update: the new budget when set or replaced, or null when the update removed it. Present only when the update changed the budget.

      - `type: "limit"`

      - `max_list_cost: BetaMonetaryAmount`

        Maximum list cost the session may accrue. List price is used regardless of any negotiated discount, so the cap fires at or before the actual charge.

        - `amount: string`

          Amount in minor units of the currency, as an integer decimal string with no leading zeros: "2500" is $25.00 and "50" is fifty cents. A string rather than a number so no float rounding is ever applied.

          maxLength: 19, pattern: ^(0|[1-9]\d*)$

        - `currency: BetaCurrency`

          Uppercase ISO-4217 currency code. `USD` is the only currency currently supported; the accepted set is closed and grows only when a new currency is priced.

    - `metadata: optional map[string]`

      The session's full metadata after the update, when this field has entries. If the field is absent or `{}`, the metadata did not change or was cleared. To get the metadata, read the session.

    - `title: optional string`

      The session's new title. Present only when the update changed it.

  - `BetaManagedAgentsSessionDeletedEvent object`

    Emitted when a session has been deleted. Terminates any active event stream — no further events will be emitted for this session.

    - `type: "session.deleted"`

    - `id: string`

      Unique identifier for this event.

    - `processed_at: string`

      Timestamp when the session was deleted.

      format: date-time

  - `BetaManagedAgentsSessionUsageEvent object`

    Periodic snapshot of the session's cumulative usage and tracked list cost.

    - `type: "session.usage"`

    - `id: string`

      Unique identifier for this event.

    - `processed_at: string`

      Timestamp when the snapshot was taken.

      format: date-time

    - `usage: BetaManagedAgentsSessionUsageSnapshot`

      The session's cumulative usage at the snapshot time.

      - `active_seconds: optional number`

        Cumulative time in seconds during which the session had at least one thread in running status. Overlapping activity from concurrent threads is counted once. This is the duration the session's runtime cost is priced on.

        format: double

      - `cache_creation: optional BetaManagedAgentsCacheCreationUsage`

        Tokens used to create prompt cache entries, broken down by cache TTL.

        - `ephemeral_1h_input_tokens: optional number`

          Tokens used to create 1-hour ephemeral cache entries.

          format: int64

        - `ephemeral_5m_input_tokens: optional number`

          Tokens used to create 5-minute ephemeral cache entries.

          format: int64

      - `cache_read_input_tokens: optional number`

        Total tokens read from prompt cache.

        format: int64

      - `input_tokens: optional number`

        Total input tokens consumed across all turns.

        format: int64

      - `list_cost: optional BetaMonetaryAmount`

        Cumulative list cost of the session across all turns, priced at public list rates.

      - `output_tokens: optional number`

        Total output tokens generated across all turns.

        format: int64

      - `server_tool_use: optional BetaManagedAgentsServerToolUsage`

        Cumulative server-executed tool usage across all turns.

        - `web_fetch_requests: optional number`

          Number of server-executed web fetch requests.

          format: int32

        - `web_search_requests: optional number`

          Number of server-executed web search requests.

          format: int32

    - `budget: optional BetaManagedAgentsBudgetLimit or null`

      The session's configured budget at the snapshot time, or null when the session has no budget.

  - `BetaManagedAgentsBedrockAgentMCPElicitationEvent object`

    An MCP server needs a person to act before it can finish a tool call, for example to sign in or give consent at a link. MCP calls this an elicitation. The person is the one who signed in through an identity provider and created the session: the `person_actor` in the session's `created_by`. The service sends this event only on a session that a person created and whose agent names a gateway that takes the person's token. On any other session, for example one whose `created_by` is a `role_actor`, a tool call whose MCP server asks ends with an error result.

    Show the request to the person, then send a `user.mcp_elicitation_response` event. Until then, or until a `user.interrupt` reaches the thread, the call waits. Such an interrupt ends the tool call with an error result, and the service applies no answer after it. The wait has no default answer and no time limit, but you can answer only while the session accepts events: a terminated or archived session accepts none. If the person needs a new link, send `accept`. A new link comes only if the MCP server asks again.

    Act on this event when it arrives. Do not wait for `session.status_idle`, which comes only when every thread is idle. The `session.thread_status_idle` event of the waiting thread has `stop_reason.type` `requires_action`, and its `stop_reason.event_ids` holds this event's id.

    - `type: "agent.mcp_elicitation"`

    - `id: string`

      Identifier for this event. A child thread's event has two copies, one in each stream, with the same id. A `user.mcp_elicitation_response` names it in `mcp_elicitation_id`.

      pattern: ^sevt_(local_)?01[1-9A-HJ-NP-Za-km-z]{22}$

    - `mcp_server_name: string`

      Name of the MCP server that asks. It is the same name as on the `agent.mcp_tool_use` event of the waiting call, and it names an entry of `mcp_servers` on the agent whose thread made the call.

    - `mcp_tool_use_id: string`

      The id of the `agent.mcp_tool_use` event of the waiting call. That event has the tool's name. If a child thread made the call, that event may be in the child thread's stream and not in the primary thread's stream. On the primary thread's copy of this event, `session_thread_id` names that thread.

      pattern: ^sevt_(local_)?01[1-9A-HJ-NP-Za-km-z]{22}$

    - `processed_at: string`

      Timestamp when this event was processed.

      format: date-time

    - `request: BetaManagedAgentsBedrockMCPElicitationRequest`

      What the MCP server asks the person to do.

      - `BetaManagedAgentsBedrockMCPElicitationURLRequest object`

        A link that the MCP server asks the person to open. The MCP server writes both the link and the message, and the service checks the form of the link and its host, not the page that it leads to. Every AWS account shares that host, so the host does not show who made the link or where it leads. Treat the link and the message as untrusted content from the MCP server. Show the person the whole link and which MCP server asks (`mcp_server_name` on the `agent.mcp_elicitation` event). Do not fetch or open the link until the person chooses to. Open it in a browser view that neither your application nor a model can read.

        - `type: "url"`

        - `message: string`

          Plain text from the MCP server, at most 10,000 characters. Empty when the MCP server gave none. The service takes the link out of this text: a word that holds the link's host reads `[link removed]`, and the whole text reads `[link removed]` when another word holds a part of the link that can be secret. Show it as plain text. Do not turn any address in it into a clickable link.

        - `url: string or null`

          The link, an `https` address of at most 8,192 bytes on the host `bedrock-agentcore.{region}.amazonaws.com`, where `{region}` is the AWS Region in the gateway's `gateway_arn`, with no port, user name or password. Only the person who created the session can read it. Every other caller gets null: to get the link, your application must read this event while signed in as that person.

    - `session_thread_id: string or null`

      The id of the child thread that made the call. It has a value only on the copy of this event in the primary thread's stream. Null on the child thread's own stream, and when the primary thread made the call. Both copies have the same `id`, so answer once.

      pattern: ^sthr_(local_)?01[1-9A-HJ-NP-Za-km-z]{22}$

  - `BetaManagedAgentsBedrockUserMCPElicitationResponseEvent object`

    An answer to an `agent.mcp_elicitation`, as the service returns it. The event list holds only the answer that the service applied. The response to your send-events request holds this event for every answer, even for an answer that the service did not apply.

    - `type: "user.mcp_elicitation_response"`

    - `id: string`

      Unique identifier for this event.

      pattern: ^sevt_(local_)?01[1-9A-HJ-NP-Za-km-z]{22}$

    - `mcp_elicitation_id: string`

      The id of the `agent.mcp_elicitation` event that this answers.

      pattern: ^sevt_(local_)?01[1-9A-HJ-NP-Za-km-z]{22}$

    - `processed_at: string or null`

      Timestamp when the service applied the answer. Null until then, so it is always null in the response to your send-events request.

      format: date-time

    - `response: BetaManagedAgentsBedrockMCPElicitationResponse`

      The answer. More types can be added: if you read a type that you do not recognize, treat the elicitation as answered.

      - `BetaManagedAgentsBedrockMCPElicitationAccept object`

        Send this in any of three cases: your application has completed the consent (see the parameters of `user.mcp_elicitation_response`), the person has already given the same consent at a different link, or the person needs a new link. The service then makes the tool call again with the same input, and writes no second `agent.mcp_tool_use` event. If the tool is by then removed or disabled, or the `mcp_servers` entry of that name has changed, the service does not make the call, and the tool call ends with an error result. If the first call already changed something, that change can happen twice. `accept` does not show that the consent succeeded: only the MCP server knows that, and it can ask again with a new `agent.mcp_elicitation`.

        - `type: "accept"`

      - `BetaManagedAgentsBedrockMCPElicitationDecline object`

        The person said no. The tool call ends with an error result.

        - `type: "decline"`

      - `BetaManagedAgentsBedrockMCPElicitationCancel object`

        The person left without choosing. The tool call ends with an error result.

        - `type: "cancel"`

    - `sent_by: BetaManagedAgentsCallerIdentity or null`

      The caller that sent this event. Null when no sender was recorded.

    - `session_thread_id: string or null`

      The id of the child thread that waited. Null if the primary thread made the call. It can also be null in the response to your send-events request, for an answer that the service did not apply. This event is in the primary thread's stream.

      pattern: ^sthr_(local_)?01[1-9A-HJ-NP-Za-km-z]{22}$

  - `BetaManagedAgentsSpanModelRequestStartEvent object`

    Emitted when a model request is initiated by the agent.

    - `type: "span.model_request_start"`

    - `id: string`

      Unique identifier for this event.

    - `processed_at: string`

      Timestamp when the model request started.

      format: date-time

  - `BetaManagedAgentsSpanModelRequestEndEvent object`

    Emitted when a model request completes.

    - `type: "span.model_request_end"`

    - `id: string`

      Unique identifier for this event.

    - `is_error: boolean or null`

      Whether the model request resulted in an error.

    - `model_request_start_id: string`

      The id of the corresponding `span.model_request_start` event.

    - `model_usage: BetaManagedAgentsSpanModelUsage`

      Token usage for this model request.

      - `cache_creation_input_tokens: number`

        Tokens used to create prompt cache in this request.

        format: int32

      - `cache_read_input_tokens: number`

        Tokens read from prompt cache in this request.

        format: int32

      - `input_tokens: number`

        Input tokens consumed by this request.

        format: int32

      - `output_tokens: number`

        Output tokens generated by this request.

        format: int32

      - `speed: optional "standard" or "fast" or null`

        Inference speed tier this request actually ran at. Mirrors `usage.speed` on /v1/messages. Only present when the fast-mode beta is active.

        - `"standard"`

        - `"fast"`

    - `processed_at: string`

      Timestamp when the model request completed.

      format: date-time

  - `BetaManagedAgentsSpanOutcomeEvaluationStartEvent object`

    Emitted when an outcome evaluation cycle begins.

    - `type: "span.outcome_evaluation_start"`

    - `id: string`

      Unique identifier for this event.

    - `iteration: number`

      0-indexed revision cycle. 0 is the first evaluation; 1 is the re-evaluation after the first revision; etc.

      format: int32

    - `outcome_id: string`

      The `outc_` ID of the outcome being evaluated.

    - `processed_at: string`

      Timestamp when outcome evaluation started.

      format: date-time

  - `BetaManagedAgentsSpanOutcomeEvaluationOngoingEvent object`

    Periodic heartbeat emitted while an outcome evaluation cycle is in progress. Distinguishes 'evaluation is actively running' from 'evaluation is stuck' between the corresponding `span.outcome_evaluation_start` and `span.outcome_evaluation_end` events.

    - `type: "span.outcome_evaluation_ongoing"`

    - `id: string`

      Unique identifier for this event.

    - `iteration: number`

      0-indexed revision cycle, matching the corresponding `span.outcome_evaluation_start`.

      format: int32

    - `outcome_id: string`

      The `outc_` ID of the outcome being evaluated.

    - `processed_at: string`

      Timestamp when this heartbeat was emitted.

      format: date-time

  - `BetaManagedAgentsSpanOutcomeEvaluationEndEvent object`

    Emitted when an outcome evaluation cycle completes. Carries the verdict and aggregate token usage. A verdict of `needs_revision` means another evaluation cycle follows; `satisfied`, `max_iterations_reached`, `failed`, or `interrupted` are terminal — no further evaluation cycles follow.

    - `type: "span.outcome_evaluation_end"`

    - `id: string`

      Unique identifier for this event.

    - `explanation: string`

      Human-readable explanation of the verdict. For `needs_revision`, describes which criteria failed and why.

    - `iteration: number`

      0-indexed revision cycle, matching the corresponding `span.outcome_evaluation_start`.

      format: int32

    - `outcome_evaluation_start_id: string`

      The id of the corresponding `span.outcome_evaluation_start` event.

    - `outcome_id: string`

      The `outc_` ID of the outcome being evaluated.

    - `processed_at: string`

      Timestamp when outcome evaluation ended.

      format: date-time

    - `result: string`

      Evaluation verdict. 'satisfied': criteria met, session goes idle. 'needs_revision': criteria not met, another revision cycle follows. 'max_iterations_reached': evaluation budget exhausted with criteria still unmet — one final acknowledgment turn follows before the session goes idle, but no further evaluation runs. 'failed': grader determined the rubric does not apply to the deliverables. 'interrupted': user sent an interrupt while evaluation was in progress.

    - `usage: BetaManagedAgentsSpanModelUsage`

      Aggregate token usage for this evaluation cycle. Sums across all grader model requests within the cycle.

  - `BetaManagedAgentsStartEvent object`

    Opens a preview of a buffered event. Carries the previewed event's type and id only. Followed by zero or more event_delta events with the same event id, normally concluded by the buffered event carrying that id. If the producing model request ends without that event (an error or interrupt mid-stream), its terminal span.model_request_end closes the preview. Only sent on stream connections that opt in via event_deltas; never appears in event history.

    - `type: "event_start"`

    - `event: BetaManagedAgentsStartEventPreview`

      The previewed event's type and id. The event type determines which delta types the preview's event_delta events carry: agent.message events stream content_delta fragments; agent.thinking previews are start-only — no deltas follow, and the buffered agent.thinking with the same id concludes them.

      - `BetaManagedAgentsAgentMessagePreview object`

        - `type: "agent.message"`

        - `id: string`

          The id the buffered agent.message will carry if it is emitted. Matches the event_id on this preview's event_delta events.

      - `BetaManagedAgentsAgentThinkingPreview object`

        - `type: "agent.thinking"`

        - `id: string`

          The id the buffered agent.thinking will carry if it is emitted. Start-only — no event_delta events follow.

  - `BetaManagedAgentsDeltaEvent object`

    An incremental update to an event that is still being streamed. Deltas are best-effort and may stop early; when the buffered event with id == event_id is produced it carries the complete content. A model request that ends early (an error or interrupt) produces no buffered event — its terminal span.model_request_end closes the preview. Only sent on stream connections that opt in via event_deltas; never appears in event history.

    - `type: "event_delta"`

    - `delta: BetaManagedAgentsDeltaContent`

      One fragment of the previewed event. The delta type is named for the previewed event's field it streams into: agent.message events stream content_delta fragments, each a partial element of the content array.

      - `type: "content_delta"`

      - `content: BetaManagedAgentsTextBlock`

        A partial element of the content array at index, typed like the element itself — the same shape the buffered agent.message carries in content.

      - `index: optional number`

        Which entry in the previewed event's content array this fragment lands in. Insert content as that entry when the index is new; append to the existing entry otherwise.

    - `event_id: string`

      The id of the event being previewed. Matches event.id on the corresponding event_start and the buffered event that reconciles the preview.

#### Example

```bash
curl https://bedrock.$AWS_REGION.amazonaws.com/anthropic/v1/sessions/$SESSION_ID/threads/$THREAD_ID/stream \
    -H 'anthropic-version: 2026-10-21' \
    -H 'anthropic-beta: managed-agents-2026-04-01' \
    --aws-sigv4 "aws:amz:$AWS_REGION:bedrock" \
    --user "$AWS_ACCESS_KEY_ID:$AWS_SECRET_ACCESS_KEY" \
    -H "x-amz-security-token: $AWS_SESSION_TOKEN"
```

##### Response (200)

```json
{
  "id": "sevt_011CZkZGPp1iBcp4kaQSihUm",
  "content": [
    {
      "text": "Summarize claim 2291.",
      "type": "text"
    }
  ],
  "sent_by": {
    "arn": "arn:aws:iam::111122223333:role/ExampleRole",
    "role_id": "AROAEXAMPLEID",
    "type": "role_actor"
  },
  "type": "user.message",
  "processed_at": "2026-03-15T10:00:00Z"
}
```

## Bedrock › Memory Stores

To set up the client, see [Claude Managed Agents for Amazon Bedrock](https://platform.claude.com/docs/en/managed-agents/amazon-bedrock?sdk=http).

### Create a Memory Store

**POST** `/anthropic/v1/memory_stores`

Create a Memory Store

#### Headers

- `"anthropic-version": optional string`

  The version of the Claude API you want to use.

  Read more about versioning and our version history [here](https://platform.claude.com/docs/en/api/versioning?sdk=http).

- `"anthropic-beta": optional array of AnthropicBeta`

  This endpoint is in beta: requests must send `managed-agents-2026-04-01` in this header.

  - `string`

  - `"computer-use-2024-10-22"`

  - `"computer-use-2025-01-24"`

  - `"output-128k-2025-02-19"`

  - `"mcp-client-2025-04-04"`

  - `"mcp-client-2025-11-20"`

  - `"dev-full-thinking-2025-05-14"`

  - `"interleaved-thinking-2025-05-14"`

  - `"code-execution-2025-05-22"`

  - `"context-1m-2025-08-07"`

  - `"context-management-2025-06-27"`

  - `"model-context-window-exceeded-2025-08-26"`

  - `"fast-mode-2026-02-01"`

  - `"output-300k-2026-03-24"`

  - `"user-profiles-2026-03-24"`

  - `"user-profiles-2026-08-18"`

  - `"user-profiles-2026-09-04"`

  - `"advisor-tool-2026-03-01"`

  - `"managed-agents-2026-04-01"`

  - `"dreaming-2026-04-21"`

  - `"thinking-token-count-2026-05-13"`

  - `"server-side-fallback-2026-06-01"`

  - `"server-side-fallback-2026-07-01"`

  - `"fallback-credit-2026-06-01"`

  - `"fallback-credit-2026-07-01"`

  - `"agent-memory-2026-07-22"`

  - `"mid-conversation-tool-changes-2026-07-01"`

  - `"compact-2026-01-12"`

  - `"computer-use-2025-11-24"`

  - `"mcp-tunnels-2026-06-22"`

  - `"structured-outputs-2025-11-13"`

  - `"task-budgets-2026-03-13"`

  - `"thinking-display-updates-2026-08-18"`

  - `"mid-conversation-output-config-2026-07-01"`

  - `"thinking-binding-controls-2026-08-01"`

  - `"mid-conversation-system-clear-at-2026-08-21"`

  - `"compact-2026-09-04"`

  - `"inline-tools-2026-09-15"`

  - `"mcp-client-2026-09-15"`

  - `"ce-plugins-2026-09-01"`

  - `"spend-limit-reads-2026-09-26"`

  - `"telemetry-destinations-2026-08-11"`

  - `"webhooks-2026-10-07"`

  - `"admin-user-sign-out-2026-10-08"`

  - `"message-threads-2026-08-12"`

  - `"analytics-usage-cost-2026-08-24"`

  - `"experimental-claude-tag-2026-10-21"`

  - `"admin-ip-allowlist-2026-10-22"`

  - `"ce-claude-code-managed-settings-2026-10-06"`

  - `"ce-connectors-2026-09-16"`

  - `"ce-project-tags-2026-10-09"`

  - `"efs-2026-10-01"`

  - `"google-managed-data-controls-2026-09-01"`

  - `"mcp-client-2026-11-21"`

  - `"platform-efs-attestation-2026-11-05"`

  - `"resumption-2026-10-08"`

  - `"thinking-display-titles-2026-12-01"`

  - `"user-profiles-billing-2026-10-01"`

#### Body parameters

- `name: string`

  The name of the memory store, 1 to 255 characters long, without control characters. Names don't have to be unique. Shown to the agent in sessions that attach the store.

  minLength: 1, maxLength: 255

- `backend: optional BetaManagedAgentsMemoryStoreBackend or null`

  Where the store's memories are kept. Omitted and null mean `{"type": "managed"}`. Can't be changed after create.

  - `BetaManagedAgentsManagedMemoryStoreBackend object`

    The service manages the memories. You supply no S3 bucket, and nothing is mounted in the sandbox.

    - `type: "managed"`

- `description: optional string`

  Free-text description of what the store contains, up to 1,024 characters. Shown to the agent in sessions that attach the store, so word it to be useful to the agent.

  maxLength: 1024

- `metadata: optional map[string]`

  Key-value pairs for your own use. At most 16 pairs, keys up to 64 characters, values up to 512 characters.

#### Returns

- `BetaManagedAgentsBedrockMemoryStore object`

  A `memory_store` on Amazon Bedrock: a named container for agent memories. Attach a store to a session via `resources[]`.

  - `type: "memory_store"`

  - `id: string`

    The unique ID of the memory store (`memstore_...`). Use it to attach the store to a session.

    pattern: ^memstore_(local_)?[0-9A-Za-z]{24}$

  - `archived_at: string or null`

    When the memory store was archived. Null if it hasn't been.

    format: date-time

  - `backend: BetaManagedAgentsMemoryStoreBackend`

    Where the store's memories are kept. It never changes.

    - `BetaManagedAgentsManagedMemoryStoreBackend object`

      The service manages the memories. You supply no S3 bucket, and nothing is mounted in the sandbox.

      - `type: "managed"`

  - `created_at: string`

    When the memory store was created.

    format: date-time

  - `created_by: BetaManagedAgentsCallerIdentity or null`

    The caller that created the memory store. Null when no creator was recorded.

    - `BetaManagedAgentsPersonActor object`

      A person who signed in through an identity provider.

      - `type: "person_actor"`

      - `issuer: string`

        The person's identity provider.

        maxLength: 512

      - `subject: string`

        The person's subject at that identity provider.

        maxLength: 1024

    - `BetaManagedAgentsRoleActor object`

      An IAM role.

      - `type: "role_actor"`

      - `arn: string`

        The IAM role's ARN.

        maxLength: 768

      - `role_id: string`

        The IAM role's unique ID.

        maxLength: 128

    - `BetaManagedAgentsIAMUserActor object`

      An IAM user.

      - `type: "iam_user_actor"`

      - `arn: string`

        The IAM user's ARN at the time of the request. Renaming the user changes its ARN and not its ID.

        maxLength: 768

      - `iam_user_id: string`

        The IAM user's unique ID.

        maxLength: 128

    - `BetaManagedAgentsRootUserActor object`

      The root user of an AWS account.

      - `type: "root_user_actor"`

      - `arn: string`

        The root user's ARN.

        maxLength: 768

  - `description: string`

    Free-text description of what the store contains. Empty string when unset.

  - `metadata: map[string]`

    Key-value pairs for your own use.

  - `name: string`

    Human-readable name for the store.

  - `resource_arn: string or null`

    ARN of the memory store itself, not of an IAM role. It never changes. Null for a store that was created without one.

    maxLength: 512

  - `updated_at: string`

    When the memory store was last changed. Archiving the store sets it too, the first time only.

    format: date-time

#### Example

```bash
curl https://bedrock.$AWS_REGION.amazonaws.com/anthropic/v1/memory_stores \
    -H 'Content-Type: application/json' \
    -H 'anthropic-version: 2026-10-21' \
    -H 'anthropic-beta: managed-agents-2026-04-01' \
    --aws-sigv4 "aws:amz:$AWS_REGION:bedrock" \
    --user "$AWS_ACCESS_KEY_ID:$AWS_SECRET_ACCESS_KEY" \
    -H "x-amz-security-token: $AWS_SESSION_TOKEN" \
    -d '{
          "name": "User Preferences",
          "description": "Per-user preferences and project context."
        }'
```

##### Response (200)

```json
{
  "id": "memstore_01Wf3kQ8tZxB2mVr7HcJ4aNd",
  "archived_at": null,
  "backend": {
    "type": "managed"
  },
  "created_at": "2026-03-15T10:00:00Z",
  "created_by": {
    "arn": "arn:aws:iam::111122223333:role/ExampleRole",
    "role_id": "AROAEXAMPLEID",
    "type": "role_actor"
  },
  "description": "Per-user preferences and project context.",
  "metadata": {},
  "name": "User Preferences",
  "resource_arn": null,
  "type": "memory_store",
  "updated_at": "2026-03-15T10:00:00Z"
}
```

### List Memory Stores

**GET** `/anthropic/v1/memory_stores`

List Memory Stores

#### Query parameters

- `"created_at[gte]": optional string`

  Return only memory stores created at or after this time (inclusive).

  format: date-time

- `"created_at[lte]": optional string`

  Return only memory stores created at or before this time.

  format: date-time

- `created_by_me: optional boolean`

  When true, returns only memory stores that the caller created. Default: false.

- `include_archived: optional boolean`

  Include archived stores in results. Defaults to false.

- `limit: optional number`

  Maximum number of stores to return per page. Default 20, maximum 100.

  format: int32, maximum: 100

- `page: optional string`

  Opaque pagination cursor from a previous response. It doesn't carry filters: resend them with every request.

#### Headers

- `"anthropic-version": optional string`

  The version of the Claude API you want to use.

  Read more about versioning and our version history [here](https://platform.claude.com/docs/en/api/versioning?sdk=http).

- `"anthropic-beta": optional array of AnthropicBeta`

  This endpoint is in beta: requests must send `managed-agents-2026-04-01` in this header.

  - `string`

  - `"computer-use-2024-10-22"`

  - `"computer-use-2025-01-24"`

  - `"output-128k-2025-02-19"`

  - `"mcp-client-2025-04-04"`

  - `"mcp-client-2025-11-20"`

  - `"dev-full-thinking-2025-05-14"`

  - `"interleaved-thinking-2025-05-14"`

  - `"code-execution-2025-05-22"`

  - `"context-1m-2025-08-07"`

  - `"context-management-2025-06-27"`

  - `"model-context-window-exceeded-2025-08-26"`

  - `"fast-mode-2026-02-01"`

  - `"output-300k-2026-03-24"`

  - `"user-profiles-2026-03-24"`

  - `"user-profiles-2026-08-18"`

  - `"user-profiles-2026-09-04"`

  - `"advisor-tool-2026-03-01"`

  - `"managed-agents-2026-04-01"`

  - `"dreaming-2026-04-21"`

  - `"thinking-token-count-2026-05-13"`

  - `"server-side-fallback-2026-06-01"`

  - `"server-side-fallback-2026-07-01"`

  - `"fallback-credit-2026-06-01"`

  - `"fallback-credit-2026-07-01"`

  - `"agent-memory-2026-07-22"`

  - `"mid-conversation-tool-changes-2026-07-01"`

  - `"compact-2026-01-12"`

  - `"computer-use-2025-11-24"`

  - `"mcp-tunnels-2026-06-22"`

  - `"structured-outputs-2025-11-13"`

  - `"task-budgets-2026-03-13"`

  - `"thinking-display-updates-2026-08-18"`

  - `"mid-conversation-output-config-2026-07-01"`

  - `"thinking-binding-controls-2026-08-01"`

  - `"mid-conversation-system-clear-at-2026-08-21"`

  - `"compact-2026-09-04"`

  - `"inline-tools-2026-09-15"`

  - `"mcp-client-2026-09-15"`

  - `"ce-plugins-2026-09-01"`

  - `"spend-limit-reads-2026-09-26"`

  - `"telemetry-destinations-2026-08-11"`

  - `"webhooks-2026-10-07"`

  - `"admin-user-sign-out-2026-10-08"`

  - `"message-threads-2026-08-12"`

  - `"analytics-usage-cost-2026-08-24"`

  - `"experimental-claude-tag-2026-10-21"`

  - `"admin-ip-allowlist-2026-10-22"`

  - `"ce-claude-code-managed-settings-2026-10-06"`

  - `"ce-connectors-2026-09-16"`

  - `"ce-project-tags-2026-10-09"`

  - `"efs-2026-10-01"`

  - `"google-managed-data-controls-2026-09-01"`

  - `"mcp-client-2026-11-21"`

  - `"platform-efs-attestation-2026-11-05"`

  - `"resumption-2026-10-08"`

  - `"thinking-display-titles-2026-12-01"`

  - `"user-profiles-billing-2026-10-01"`

#### Returns

- `data: array of BetaManagedAgentsBedrockMemoryStoreListItem`

  Memory stores on this page, newest first.

  - `type: "memory_store"`

  - `id: string`

    The unique ID of the memory store (`memstore_...`). Use it to attach the store to a session.

    pattern: ^memstore_(local_)?[0-9A-Za-z]{24}$

  - `archived_at: string or null`

    When the memory store was archived. Null if it hasn't been.

    format: date-time

  - `created_at: string`

    When the memory store was created.

    format: date-time

  - `created_by_me: boolean`

    True when the caller that made this list request created the memory store. Otherwise false.

  - `name: string`

    Human-readable name for the store.

  - `resource_arn: string or null`

    ARN of the memory store itself, not of an IAM role. It never changes. Null for a store that was created without one.

    maxLength: 512

  - `updated_at: string`

    When the memory store was last changed. Archiving the store sets it too, the first time only.

    format: date-time

- `next_page: string or null`

  Opaque cursor for the next page, or `null` if there are no more results.

  pattern: ^page_[A-Za-z0-9_-]+$

#### Example

```bash
curl https://bedrock.$AWS_REGION.amazonaws.com/anthropic/v1/memory_stores \
    -H 'anthropic-version: 2026-10-21' \
    -H 'anthropic-beta: managed-agents-2026-04-01' \
    --aws-sigv4 "aws:amz:$AWS_REGION:bedrock" \
    --user "$AWS_ACCESS_KEY_ID:$AWS_SECRET_ACCESS_KEY" \
    -H "x-amz-security-token: $AWS_SESSION_TOKEN"
```

##### Response (200)

```json
{
  "data": [
    {
      "id": "memstore_01Wf3kQ8tZxB2mVr7HcJ4aNd",
      "archived_at": null,
      "created_at": "2026-03-15T10:00:00Z",
      "created_by_me": true,
      "name": "User Preferences",
      "resource_arn": null,
      "type": "memory_store",
      "updated_at": "2026-03-15T10:00:00Z"
    }
  ],
  "next_page": "page_N"
}
```

### Retrieve a Memory Store

**GET** `/anthropic/v1/memory_stores/{memory_store_id}`

Retrieve a Memory Store

#### Path parameters

- `memory_store_id: string`

  The ID of the memory store to retrieve (`memstore_...`).

#### Headers

- `"anthropic-version": optional string`

  The version of the Claude API you want to use.

  Read more about versioning and our version history [here](https://platform.claude.com/docs/en/api/versioning?sdk=http).

- `"anthropic-beta": optional array of AnthropicBeta`

  This endpoint is in beta: requests must send `managed-agents-2026-04-01` in this header.

  - `string`

  - `"computer-use-2024-10-22"`

  - `"computer-use-2025-01-24"`

  - `"output-128k-2025-02-19"`

  - `"mcp-client-2025-04-04"`

  - `"mcp-client-2025-11-20"`

  - `"dev-full-thinking-2025-05-14"`

  - `"interleaved-thinking-2025-05-14"`

  - `"code-execution-2025-05-22"`

  - `"context-1m-2025-08-07"`

  - `"context-management-2025-06-27"`

  - `"model-context-window-exceeded-2025-08-26"`

  - `"fast-mode-2026-02-01"`

  - `"output-300k-2026-03-24"`

  - `"user-profiles-2026-03-24"`

  - `"user-profiles-2026-08-18"`

  - `"user-profiles-2026-09-04"`

  - `"advisor-tool-2026-03-01"`

  - `"managed-agents-2026-04-01"`

  - `"dreaming-2026-04-21"`

  - `"thinking-token-count-2026-05-13"`

  - `"server-side-fallback-2026-06-01"`

  - `"server-side-fallback-2026-07-01"`

  - `"fallback-credit-2026-06-01"`

  - `"fallback-credit-2026-07-01"`

  - `"agent-memory-2026-07-22"`

  - `"mid-conversation-tool-changes-2026-07-01"`

  - `"compact-2026-01-12"`

  - `"computer-use-2025-11-24"`

  - `"mcp-tunnels-2026-06-22"`

  - `"structured-outputs-2025-11-13"`

  - `"task-budgets-2026-03-13"`

  - `"thinking-display-updates-2026-08-18"`

  - `"mid-conversation-output-config-2026-07-01"`

  - `"thinking-binding-controls-2026-08-01"`

  - `"mid-conversation-system-clear-at-2026-08-21"`

  - `"compact-2026-09-04"`

  - `"inline-tools-2026-09-15"`

  - `"mcp-client-2026-09-15"`

  - `"ce-plugins-2026-09-01"`

  - `"spend-limit-reads-2026-09-26"`

  - `"telemetry-destinations-2026-08-11"`

  - `"webhooks-2026-10-07"`

  - `"admin-user-sign-out-2026-10-08"`

  - `"message-threads-2026-08-12"`

  - `"analytics-usage-cost-2026-08-24"`

  - `"experimental-claude-tag-2026-10-21"`

  - `"admin-ip-allowlist-2026-10-22"`

  - `"ce-claude-code-managed-settings-2026-10-06"`

  - `"ce-connectors-2026-09-16"`

  - `"ce-project-tags-2026-10-09"`

  - `"efs-2026-10-01"`

  - `"google-managed-data-controls-2026-09-01"`

  - `"mcp-client-2026-11-21"`

  - `"platform-efs-attestation-2026-11-05"`

  - `"resumption-2026-10-08"`

  - `"thinking-display-titles-2026-12-01"`

  - `"user-profiles-billing-2026-10-01"`

#### Returns

- `BetaManagedAgentsBedrockMemoryStore object`

  A `memory_store` on Amazon Bedrock: a named container for agent memories. Attach a store to a session via `resources[]`.

  - `type: "memory_store"`

  - `id: string`

    The unique ID of the memory store (`memstore_...`). Use it to attach the store to a session.

    pattern: ^memstore_(local_)?[0-9A-Za-z]{24}$

  - `archived_at: string or null`

    When the memory store was archived. Null if it hasn't been.

    format: date-time

  - `backend: BetaManagedAgentsMemoryStoreBackend`

    Where the store's memories are kept. It never changes.

    - `BetaManagedAgentsManagedMemoryStoreBackend object`

      The service manages the memories. You supply no S3 bucket, and nothing is mounted in the sandbox.

      - `type: "managed"`

  - `created_at: string`

    When the memory store was created.

    format: date-time

  - `created_by: BetaManagedAgentsCallerIdentity or null`

    The caller that created the memory store. Null when no creator was recorded.

    - `BetaManagedAgentsPersonActor object`

      A person who signed in through an identity provider.

      - `type: "person_actor"`

      - `issuer: string`

        The person's identity provider.

        maxLength: 512

      - `subject: string`

        The person's subject at that identity provider.

        maxLength: 1024

    - `BetaManagedAgentsRoleActor object`

      An IAM role.

      - `type: "role_actor"`

      - `arn: string`

        The IAM role's ARN.

        maxLength: 768

      - `role_id: string`

        The IAM role's unique ID.

        maxLength: 128

    - `BetaManagedAgentsIAMUserActor object`

      An IAM user.

      - `type: "iam_user_actor"`

      - `arn: string`

        The IAM user's ARN at the time of the request. Renaming the user changes its ARN and not its ID.

        maxLength: 768

      - `iam_user_id: string`

        The IAM user's unique ID.

        maxLength: 128

    - `BetaManagedAgentsRootUserActor object`

      The root user of an AWS account.

      - `type: "root_user_actor"`

      - `arn: string`

        The root user's ARN.

        maxLength: 768

  - `description: string`

    Free-text description of what the store contains. Empty string when unset.

  - `metadata: map[string]`

    Key-value pairs for your own use.

  - `name: string`

    Human-readable name for the store.

  - `resource_arn: string or null`

    ARN of the memory store itself, not of an IAM role. It never changes. Null for a store that was created without one.

    maxLength: 512

  - `updated_at: string`

    When the memory store was last changed. Archiving the store sets it too, the first time only.

    format: date-time

#### Example

```bash
curl https://bedrock.$AWS_REGION.amazonaws.com/anthropic/v1/memory_stores/$MEMORY_STORE_ID \
    -H 'anthropic-version: 2026-10-21' \
    -H 'anthropic-beta: managed-agents-2026-04-01' \
    --aws-sigv4 "aws:amz:$AWS_REGION:bedrock" \
    --user "$AWS_ACCESS_KEY_ID:$AWS_SECRET_ACCESS_KEY" \
    -H "x-amz-security-token: $AWS_SESSION_TOKEN"
```

##### Response (200)

```json
{
  "id": "memstore_01Wf3kQ8tZxB2mVr7HcJ4aNd",
  "archived_at": null,
  "backend": {
    "type": "managed"
  },
  "created_at": "2026-03-15T10:00:00Z",
  "created_by": {
    "arn": "arn:aws:iam::111122223333:role/ExampleRole",
    "role_id": "AROAEXAMPLEID",
    "type": "role_actor"
  },
  "description": "Per-user preferences and project context.",
  "metadata": {},
  "name": "User Preferences",
  "resource_arn": null,
  "type": "memory_store",
  "updated_at": "2026-03-15T10:00:00Z"
}
```

### Update a Memory Store

**POST** `/anthropic/v1/memory_stores/{memory_store_id}`

Update a Memory Store

#### Path parameters

- `memory_store_id: string`

  The ID of the memory store to update (`memstore_...`). The request fails with HTTP status 400 if the store is archived.

#### Headers

- `"anthropic-version": optional string`

  The version of the Claude API you want to use.

  Read more about versioning and our version history [here](https://platform.claude.com/docs/en/api/versioning?sdk=http).

- `"anthropic-beta": optional array of AnthropicBeta`

  This endpoint is in beta: requests must send `managed-agents-2026-04-01` in this header.

  - `string`

  - `"computer-use-2024-10-22"`

  - `"computer-use-2025-01-24"`

  - `"output-128k-2025-02-19"`

  - `"mcp-client-2025-04-04"`

  - `"mcp-client-2025-11-20"`

  - `"dev-full-thinking-2025-05-14"`

  - `"interleaved-thinking-2025-05-14"`

  - `"code-execution-2025-05-22"`

  - `"context-1m-2025-08-07"`

  - `"context-management-2025-06-27"`

  - `"model-context-window-exceeded-2025-08-26"`

  - `"fast-mode-2026-02-01"`

  - `"output-300k-2026-03-24"`

  - `"user-profiles-2026-03-24"`

  - `"user-profiles-2026-08-18"`

  - `"user-profiles-2026-09-04"`

  - `"advisor-tool-2026-03-01"`

  - `"managed-agents-2026-04-01"`

  - `"dreaming-2026-04-21"`

  - `"thinking-token-count-2026-05-13"`

  - `"server-side-fallback-2026-06-01"`

  - `"server-side-fallback-2026-07-01"`

  - `"fallback-credit-2026-06-01"`

  - `"fallback-credit-2026-07-01"`

  - `"agent-memory-2026-07-22"`

  - `"mid-conversation-tool-changes-2026-07-01"`

  - `"compact-2026-01-12"`

  - `"computer-use-2025-11-24"`

  - `"mcp-tunnels-2026-06-22"`

  - `"structured-outputs-2025-11-13"`

  - `"task-budgets-2026-03-13"`

  - `"thinking-display-updates-2026-08-18"`

  - `"mid-conversation-output-config-2026-07-01"`

  - `"thinking-binding-controls-2026-08-01"`

  - `"mid-conversation-system-clear-at-2026-08-21"`

  - `"compact-2026-09-04"`

  - `"inline-tools-2026-09-15"`

  - `"mcp-client-2026-09-15"`

  - `"ce-plugins-2026-09-01"`

  - `"spend-limit-reads-2026-09-26"`

  - `"telemetry-destinations-2026-08-11"`

  - `"webhooks-2026-10-07"`

  - `"admin-user-sign-out-2026-10-08"`

  - `"message-threads-2026-08-12"`

  - `"analytics-usage-cost-2026-08-24"`

  - `"experimental-claude-tag-2026-10-21"`

  - `"admin-ip-allowlist-2026-10-22"`

  - `"ce-claude-code-managed-settings-2026-10-06"`

  - `"ce-connectors-2026-09-16"`

  - `"ce-project-tags-2026-10-09"`

  - `"efs-2026-10-01"`

  - `"google-managed-data-controls-2026-09-01"`

  - `"mcp-client-2026-11-21"`

  - `"platform-efs-attestation-2026-11-05"`

  - `"resumption-2026-10-08"`

  - `"thinking-display-titles-2026-12-01"`

  - `"user-profiles-billing-2026-10-01"`

#### Body parameters

- `description: optional string or null`

  New description for the store, up to 1,024 characters. Pass an empty string to clear it.

  maxLength: 1024

- `metadata: optional map[string] or null`

  Changes to apply to the memory store's metadata. Keys you leave out keep their values.

  Set a key to a string to add or replace it, or to `null` to remove it. After the change, the metadata can hold at most 16 key-value pairs. Keys are 1 to 64 characters long and values at most 512 characters.

- `name: optional string or null`

  The new name of the memory store, 1 to 255 characters long, without control characters.

  Sessions created after the change use the new name for the store's directory under `/mnt/memory/`.

  minLength: 1, maxLength: 255

#### Returns

- `BetaManagedAgentsBedrockMemoryStore object`

  A `memory_store` on Amazon Bedrock: a named container for agent memories. Attach a store to a session via `resources[]`.

  - `type: "memory_store"`

  - `id: string`

    The unique ID of the memory store (`memstore_...`). Use it to attach the store to a session.

    pattern: ^memstore_(local_)?[0-9A-Za-z]{24}$

  - `archived_at: string or null`

    When the memory store was archived. Null if it hasn't been.

    format: date-time

  - `backend: BetaManagedAgentsMemoryStoreBackend`

    Where the store's memories are kept. It never changes.

    - `BetaManagedAgentsManagedMemoryStoreBackend object`

      The service manages the memories. You supply no S3 bucket, and nothing is mounted in the sandbox.

      - `type: "managed"`

  - `created_at: string`

    When the memory store was created.

    format: date-time

  - `created_by: BetaManagedAgentsCallerIdentity or null`

    The caller that created the memory store. Null when no creator was recorded.

    - `BetaManagedAgentsPersonActor object`

      A person who signed in through an identity provider.

      - `type: "person_actor"`

      - `issuer: string`

        The person's identity provider.

        maxLength: 512

      - `subject: string`

        The person's subject at that identity provider.

        maxLength: 1024

    - `BetaManagedAgentsRoleActor object`

      An IAM role.

      - `type: "role_actor"`

      - `arn: string`

        The IAM role's ARN.

        maxLength: 768

      - `role_id: string`

        The IAM role's unique ID.

        maxLength: 128

    - `BetaManagedAgentsIAMUserActor object`

      An IAM user.

      - `type: "iam_user_actor"`

      - `arn: string`

        The IAM user's ARN at the time of the request. Renaming the user changes its ARN and not its ID.

        maxLength: 768

      - `iam_user_id: string`

        The IAM user's unique ID.

        maxLength: 128

    - `BetaManagedAgentsRootUserActor object`

      The root user of an AWS account.

      - `type: "root_user_actor"`

      - `arn: string`

        The root user's ARN.

        maxLength: 768

  - `description: string`

    Free-text description of what the store contains. Empty string when unset.

  - `metadata: map[string]`

    Key-value pairs for your own use.

  - `name: string`

    Human-readable name for the store.

  - `resource_arn: string or null`

    ARN of the memory store itself, not of an IAM role. It never changes. Null for a store that was created without one.

    maxLength: 512

  - `updated_at: string`

    When the memory store was last changed. Archiving the store sets it too, the first time only.

    format: date-time

#### Example

```bash
curl https://bedrock.$AWS_REGION.amazonaws.com/anthropic/v1/memory_stores/$MEMORY_STORE_ID \
    -H 'Content-Type: application/json' \
    -H 'anthropic-version: 2026-10-21' \
    -H 'anthropic-beta: managed-agents-2026-04-01' \
    --aws-sigv4 "aws:amz:$AWS_REGION:bedrock" \
    --user "$AWS_ACCESS_KEY_ID:$AWS_SECRET_ACCESS_KEY" \
    -H "x-amz-security-token: $AWS_SESSION_TOKEN" \
    -d '{}'
```

##### Response (200)

```json
{
  "id": "memstore_01Wf3kQ8tZxB2mVr7HcJ4aNd",
  "archived_at": null,
  "backend": {
    "type": "managed"
  },
  "created_at": "2026-03-15T10:00:00Z",
  "created_by": {
    "arn": "arn:aws:iam::111122223333:role/ExampleRole",
    "role_id": "AROAEXAMPLEID",
    "type": "role_actor"
  },
  "description": "Per-user preferences and project context.",
  "metadata": {},
  "name": "User Preferences",
  "resource_arn": null,
  "type": "memory_store",
  "updated_at": "2026-03-15T10:00:00Z"
}
```

### Delete a Memory Store

**DELETE** `/anthropic/v1/memory_stores/{memory_store_id}`

Delete a Memory Store

#### Path parameters

- `memory_store_id: string`

  The ID of the memory store to delete (`memstore_...`). Deleting a store can't be undone, and no other store can take its ID.

#### Headers

- `"anthropic-version": optional string`

  The version of the Claude API you want to use.

  Read more about versioning and our version history [here](https://platform.claude.com/docs/en/api/versioning?sdk=http).

- `"anthropic-beta": optional array of AnthropicBeta`

  This endpoint is in beta: requests must send `managed-agents-2026-04-01` in this header.

  - `string`

  - `"computer-use-2024-10-22"`

  - `"computer-use-2025-01-24"`

  - `"output-128k-2025-02-19"`

  - `"mcp-client-2025-04-04"`

  - `"mcp-client-2025-11-20"`

  - `"dev-full-thinking-2025-05-14"`

  - `"interleaved-thinking-2025-05-14"`

  - `"code-execution-2025-05-22"`

  - `"context-1m-2025-08-07"`

  - `"context-management-2025-06-27"`

  - `"model-context-window-exceeded-2025-08-26"`

  - `"fast-mode-2026-02-01"`

  - `"output-300k-2026-03-24"`

  - `"user-profiles-2026-03-24"`

  - `"user-profiles-2026-08-18"`

  - `"user-profiles-2026-09-04"`

  - `"advisor-tool-2026-03-01"`

  - `"managed-agents-2026-04-01"`

  - `"dreaming-2026-04-21"`

  - `"thinking-token-count-2026-05-13"`

  - `"server-side-fallback-2026-06-01"`

  - `"server-side-fallback-2026-07-01"`

  - `"fallback-credit-2026-06-01"`

  - `"fallback-credit-2026-07-01"`

  - `"agent-memory-2026-07-22"`

  - `"mid-conversation-tool-changes-2026-07-01"`

  - `"compact-2026-01-12"`

  - `"computer-use-2025-11-24"`

  - `"mcp-tunnels-2026-06-22"`

  - `"structured-outputs-2025-11-13"`

  - `"task-budgets-2026-03-13"`

  - `"thinking-display-updates-2026-08-18"`

  - `"mid-conversation-output-config-2026-07-01"`

  - `"thinking-binding-controls-2026-08-01"`

  - `"mid-conversation-system-clear-at-2026-08-21"`

  - `"compact-2026-09-04"`

  - `"inline-tools-2026-09-15"`

  - `"mcp-client-2026-09-15"`

  - `"ce-plugins-2026-09-01"`

  - `"spend-limit-reads-2026-09-26"`

  - `"telemetry-destinations-2026-08-11"`

  - `"webhooks-2026-10-07"`

  - `"admin-user-sign-out-2026-10-08"`

  - `"message-threads-2026-08-12"`

  - `"analytics-usage-cost-2026-08-24"`

  - `"experimental-claude-tag-2026-10-21"`

  - `"admin-ip-allowlist-2026-10-22"`

  - `"ce-claude-code-managed-settings-2026-10-06"`

  - `"ce-connectors-2026-09-16"`

  - `"ce-project-tags-2026-10-09"`

  - `"efs-2026-10-01"`

  - `"google-managed-data-controls-2026-09-01"`

  - `"mcp-client-2026-11-21"`

  - `"platform-efs-attestation-2026-11-05"`

  - `"resumption-2026-10-08"`

  - `"thinking-display-titles-2026-12-01"`

  - `"user-profiles-billing-2026-10-01"`

#### Returns

- `BetaManagedAgentsDeletedMemoryStore object`

  Confirmation that a `memory_store` was deleted.

  - `type: "memory_store_deleted"`

  - `memory_store_id: string`

    ID of the deleted memory store (a `memstore_...` identifier). The store and all its memories and versions are no longer retrievable.

  - `id: string`

    **Deprecated**: Use `memory_store_id` instead.

    ID of the deleted memory store (a `memstore_...` identifier). The store and all its memories and versions are no longer retrievable.

#### Example

```bash
curl https://bedrock.$AWS_REGION.amazonaws.com/anthropic/v1/memory_stores/$MEMORY_STORE_ID \
    -X DELETE \
    -H 'anthropic-version: 2026-10-21' \
    -H 'anthropic-beta: managed-agents-2026-04-01' \
    --aws-sigv4 "aws:amz:$AWS_REGION:bedrock" \
    --user "$AWS_ACCESS_KEY_ID:$AWS_SECRET_ACCESS_KEY" \
    -H "x-amz-security-token: $AWS_SESSION_TOKEN"
```

##### Response (200)

```json
{
  "id": "id",
  "memory_store_id": "memory_store_id",
  "type": "memory_store_deleted"
}
```

### Archive a Memory Store

**POST** `/anthropic/v1/memory_stores/{memory_store_id}/archive`

Archive a Memory Store

#### Path parameters

- `memory_store_id: string`

  The ID of the memory store to archive (`memstore_...`). Archiving can't be undone. Archiving a store that is already archived returns it unchanged.

#### Headers

- `"anthropic-version": optional string`

  The version of the Claude API you want to use.

  Read more about versioning and our version history [here](https://platform.claude.com/docs/en/api/versioning?sdk=http).

- `"anthropic-beta": optional array of AnthropicBeta`

  This endpoint is in beta: requests must send `managed-agents-2026-04-01` in this header.

  - `string`

  - `"computer-use-2024-10-22"`

  - `"computer-use-2025-01-24"`

  - `"output-128k-2025-02-19"`

  - `"mcp-client-2025-04-04"`

  - `"mcp-client-2025-11-20"`

  - `"dev-full-thinking-2025-05-14"`

  - `"interleaved-thinking-2025-05-14"`

  - `"code-execution-2025-05-22"`

  - `"context-1m-2025-08-07"`

  - `"context-management-2025-06-27"`

  - `"model-context-window-exceeded-2025-08-26"`

  - `"fast-mode-2026-02-01"`

  - `"output-300k-2026-03-24"`

  - `"user-profiles-2026-03-24"`

  - `"user-profiles-2026-08-18"`

  - `"user-profiles-2026-09-04"`

  - `"advisor-tool-2026-03-01"`

  - `"managed-agents-2026-04-01"`

  - `"dreaming-2026-04-21"`

  - `"thinking-token-count-2026-05-13"`

  - `"server-side-fallback-2026-06-01"`

  - `"server-side-fallback-2026-07-01"`

  - `"fallback-credit-2026-06-01"`

  - `"fallback-credit-2026-07-01"`

  - `"agent-memory-2026-07-22"`

  - `"mid-conversation-tool-changes-2026-07-01"`

  - `"compact-2026-01-12"`

  - `"computer-use-2025-11-24"`

  - `"mcp-tunnels-2026-06-22"`

  - `"structured-outputs-2025-11-13"`

  - `"task-budgets-2026-03-13"`

  - `"thinking-display-updates-2026-08-18"`

  - `"mid-conversation-output-config-2026-07-01"`

  - `"thinking-binding-controls-2026-08-01"`

  - `"mid-conversation-system-clear-at-2026-08-21"`

  - `"compact-2026-09-04"`

  - `"inline-tools-2026-09-15"`

  - `"mcp-client-2026-09-15"`

  - `"ce-plugins-2026-09-01"`

  - `"spend-limit-reads-2026-09-26"`

  - `"telemetry-destinations-2026-08-11"`

  - `"webhooks-2026-10-07"`

  - `"admin-user-sign-out-2026-10-08"`

  - `"message-threads-2026-08-12"`

  - `"analytics-usage-cost-2026-08-24"`

  - `"experimental-claude-tag-2026-10-21"`

  - `"admin-ip-allowlist-2026-10-22"`

  - `"ce-claude-code-managed-settings-2026-10-06"`

  - `"ce-connectors-2026-09-16"`

  - `"ce-project-tags-2026-10-09"`

  - `"efs-2026-10-01"`

  - `"google-managed-data-controls-2026-09-01"`

  - `"mcp-client-2026-11-21"`

  - `"platform-efs-attestation-2026-11-05"`

  - `"resumption-2026-10-08"`

  - `"thinking-display-titles-2026-12-01"`

  - `"user-profiles-billing-2026-10-01"`

#### Returns

- `BetaManagedAgentsBedrockMemoryStore object`

  A `memory_store` on Amazon Bedrock: a named container for agent memories. Attach a store to a session via `resources[]`.

  - `type: "memory_store"`

  - `id: string`

    The unique ID of the memory store (`memstore_...`). Use it to attach the store to a session.

    pattern: ^memstore_(local_)?[0-9A-Za-z]{24}$

  - `archived_at: string or null`

    When the memory store was archived. Null if it hasn't been.

    format: date-time

  - `backend: BetaManagedAgentsMemoryStoreBackend`

    Where the store's memories are kept. It never changes.

    - `BetaManagedAgentsManagedMemoryStoreBackend object`

      The service manages the memories. You supply no S3 bucket, and nothing is mounted in the sandbox.

      - `type: "managed"`

  - `created_at: string`

    When the memory store was created.

    format: date-time

  - `created_by: BetaManagedAgentsCallerIdentity or null`

    The caller that created the memory store. Null when no creator was recorded.

    - `BetaManagedAgentsPersonActor object`

      A person who signed in through an identity provider.

      - `type: "person_actor"`

      - `issuer: string`

        The person's identity provider.

        maxLength: 512

      - `subject: string`

        The person's subject at that identity provider.

        maxLength: 1024

    - `BetaManagedAgentsRoleActor object`

      An IAM role.

      - `type: "role_actor"`

      - `arn: string`

        The IAM role's ARN.

        maxLength: 768

      - `role_id: string`

        The IAM role's unique ID.

        maxLength: 128

    - `BetaManagedAgentsIAMUserActor object`

      An IAM user.

      - `type: "iam_user_actor"`

      - `arn: string`

        The IAM user's ARN at the time of the request. Renaming the user changes its ARN and not its ID.

        maxLength: 768

      - `iam_user_id: string`

        The IAM user's unique ID.

        maxLength: 128

    - `BetaManagedAgentsRootUserActor object`

      The root user of an AWS account.

      - `type: "root_user_actor"`

      - `arn: string`

        The root user's ARN.

        maxLength: 768

  - `description: string`

    Free-text description of what the store contains. Empty string when unset.

  - `metadata: map[string]`

    Key-value pairs for your own use.

  - `name: string`

    Human-readable name for the store.

  - `resource_arn: string or null`

    ARN of the memory store itself, not of an IAM role. It never changes. Null for a store that was created without one.

    maxLength: 512

  - `updated_at: string`

    When the memory store was last changed. Archiving the store sets it too, the first time only.

    format: date-time

#### Example

```bash
curl https://bedrock.$AWS_REGION.amazonaws.com/anthropic/v1/memory_stores/$MEMORY_STORE_ID/archive \
    -X POST \
    -H 'anthropic-version: 2026-10-21' \
    -H 'anthropic-beta: managed-agents-2026-04-01' \
    --aws-sigv4 "aws:amz:$AWS_REGION:bedrock" \
    --user "$AWS_ACCESS_KEY_ID:$AWS_SECRET_ACCESS_KEY" \
    -H "x-amz-security-token: $AWS_SESSION_TOKEN"
```

##### Response (200)

```json
{
  "id": "memstore_01Wf3kQ8tZxB2mVr7HcJ4aNd",
  "archived_at": null,
  "backend": {
    "type": "managed"
  },
  "created_at": "2026-03-15T10:00:00Z",
  "created_by": {
    "arn": "arn:aws:iam::111122223333:role/ExampleRole",
    "role_id": "AROAEXAMPLEID",
    "type": "role_actor"
  },
  "description": "Per-user preferences and project context.",
  "metadata": {},
  "name": "User Preferences",
  "resource_arn": null,
  "type": "memory_store",
  "updated_at": "2026-03-15T10:00:00Z"
}
```

## Bedrock › Memory Stores › Memories

### Create a Memory

**POST** `/anthropic/v1/memory_stores/{memory_store_id}/memories`

Create a Memory

#### Path parameters

- `memory_store_id: string`

  The ID of the memory store to create the memory in (`memstore_...`).

#### Query parameters

- `view: optional BetaManagedAgentsMemoryView`

  Whether a `memory` or `memory_version` in the response includes its `content`. Defaults to `full` on retrieve operations and to `basic` on list, create, and update operations.

  With `full`, list operations return at most 20 items per page.

  - `"basic"`

    Return the object with `content` set to `null`. The `content_size_bytes` and `content_sha256` fields remain populated, so sync clients can diff without fetching content.

  - `"full"`

    Return the object with `content` populated. On list endpoints, `view=full` caps `limit` at 20.

#### Headers

- `"anthropic-version": optional string`

  The version of the Claude API you want to use.

  Read more about versioning and our version history [here](https://platform.claude.com/docs/en/api/versioning?sdk=http).

- `"anthropic-beta": optional array of AnthropicBeta`

  This endpoint is in beta: requests must send `managed-agents-2026-04-01` in this header.

  - `string`

  - `"computer-use-2024-10-22"`

  - `"computer-use-2025-01-24"`

  - `"output-128k-2025-02-19"`

  - `"mcp-client-2025-04-04"`

  - `"mcp-client-2025-11-20"`

  - `"dev-full-thinking-2025-05-14"`

  - `"interleaved-thinking-2025-05-14"`

  - `"code-execution-2025-05-22"`

  - `"context-1m-2025-08-07"`

  - `"context-management-2025-06-27"`

  - `"model-context-window-exceeded-2025-08-26"`

  - `"fast-mode-2026-02-01"`

  - `"output-300k-2026-03-24"`

  - `"user-profiles-2026-03-24"`

  - `"user-profiles-2026-08-18"`

  - `"user-profiles-2026-09-04"`

  - `"advisor-tool-2026-03-01"`

  - `"managed-agents-2026-04-01"`

  - `"dreaming-2026-04-21"`

  - `"thinking-token-count-2026-05-13"`

  - `"server-side-fallback-2026-06-01"`

  - `"server-side-fallback-2026-07-01"`

  - `"fallback-credit-2026-06-01"`

  - `"fallback-credit-2026-07-01"`

  - `"agent-memory-2026-07-22"`

  - `"mid-conversation-tool-changes-2026-07-01"`

  - `"compact-2026-01-12"`

  - `"computer-use-2025-11-24"`

  - `"mcp-tunnels-2026-06-22"`

  - `"structured-outputs-2025-11-13"`

  - `"task-budgets-2026-03-13"`

  - `"thinking-display-updates-2026-08-18"`

  - `"mid-conversation-output-config-2026-07-01"`

  - `"thinking-binding-controls-2026-08-01"`

  - `"mid-conversation-system-clear-at-2026-08-21"`

  - `"compact-2026-09-04"`

  - `"inline-tools-2026-09-15"`

  - `"mcp-client-2026-09-15"`

  - `"ce-plugins-2026-09-01"`

  - `"spend-limit-reads-2026-09-26"`

  - `"telemetry-destinations-2026-08-11"`

  - `"webhooks-2026-10-07"`

  - `"admin-user-sign-out-2026-10-08"`

  - `"message-threads-2026-08-12"`

  - `"analytics-usage-cost-2026-08-24"`

  - `"experimental-claude-tag-2026-10-21"`

  - `"admin-ip-allowlist-2026-10-22"`

  - `"ce-claude-code-managed-settings-2026-10-06"`

  - `"ce-connectors-2026-09-16"`

  - `"ce-project-tags-2026-10-09"`

  - `"efs-2026-10-01"`

  - `"google-managed-data-controls-2026-09-01"`

  - `"mcp-client-2026-11-21"`

  - `"platform-efs-attestation-2026-11-05"`

  - `"resumption-2026-10-08"`

  - `"thinking-display-titles-2026-12-01"`

  - `"user-profiles-billing-2026-10-01"`

#### Body parameters

- `content: string or null`

  The UTF-8 text content of the new memory. Pass `""` to create an empty memory.

  The maximum size is 100 kB (102,400 bytes).

- `path: string`

  The path of the new memory, such as `/projects/foo/notes.md`. Paths are case-sensitive.

  A path starts with `/` and has 1 to 20 segments. A segment can't be empty and can't be `.` or `..`. A path can't contain control characters, format characters, or the line and paragraph separators U+2028 and U+2029. It must be in Unicode Normalization Form C and at most 1,024 bytes long.

  minLength: 2, maxLength: 1024, pattern: ^(/[^/ ]+)+$

#### Returns

- `BetaManagedAgentsMemory object`

  A text document at a path inside a memory store.

  `content` is `null` when the response uses `view=basic`. `content_size_bytes` and `content_sha256` are always set, so you can detect changes without fetching the content. To retrieve, update, or delete a memory, pass its ID, which stays the same when its path changes.

  See the [memory guide](https://platform.claude.com/docs/en/managed-agents/memory?sdk=http#view-and-edit-memories) to learn more about working with memories.

  - `type: "memory"`

  - `id: string`

    The unique ID of the memory (`mem_...`). It stays the same when the memory's path changes.

    To retrieve, update, or delete the memory, pass this ID.

  - `content_sha256: string`

    Lowercase hex SHA-256 digest of the UTF-8 `content` bytes (64 characters). The server applies no normalization, so clients can compute the same hash locally for staleness checks and as the value for a `content_sha256` precondition on update. Always populated, regardless of `view`.

  - `content_size_bytes: number`

    The size of the memory's `content` in UTF-8 bytes. It is set regardless of `view`.

    format: int32

  - `created_at: string`

    When this memory was created, in RFC 3339 format.

    format: date-time

  - `memory_store_id: string`

    ID of the memory store this memory belongs to (a `memstore_...` value).

  - `memory_version_id: string`

    The ID of the memory version that holds the memory's current content (`memver_...`).

    Memory versions don't have a flag that marks the latest one. Compare their IDs with this field instead.

    See the [memory guide](https://platform.claude.com/docs/en/managed-agents/memory?sdk=http#audit-memory-changes) to learn more about memory versions.

  - `path: string`

    Hierarchical path of the memory within the store, e.g. `/projects/foo/notes.md`. Always starts with `/`. Paths are case-sensitive and unique within a store. Maximum 1,024 bytes.

  - `updated_at: string`

    When the memory was last changed, in RFC 3339.

    To find out who made the change, look at `created_by` on the memory version that `memory_version_id` references.

    format: date-time

  - `content: optional string or null`

    The memory's UTF-8 text content, or `null` when the response uses `view=basic`.

    The maximum size is 100 kB (102,400 bytes).

#### Example

```bash
curl https://bedrock.$AWS_REGION.amazonaws.com/anthropic/v1/memory_stores/$MEMORY_STORE_ID/memories \
    -H 'Content-Type: application/json' \
    -H 'anthropic-version: 2026-10-21' \
    -H 'anthropic-beta: managed-agents-2026-04-01' \
    --aws-sigv4 "aws:amz:$AWS_REGION:bedrock" \
    --user "$AWS_ACCESS_KEY_ID:$AWS_SECRET_ACCESS_KEY" \
    -H "x-amz-security-token: $AWS_SESSION_TOKEN" \
    -d '{
          "content": "content",
          "path": "/P"
        }'
```

##### Response (200)

```json
{
  "id": "id",
  "content_sha256": "content_sha256",
  "content_size_bytes": 0,
  "created_at": "2019-12-27T18:11:19.117Z",
  "memory_store_id": "memory_store_id",
  "memory_version_id": "memory_version_id",
  "path": "path",
  "type": "memory",
  "updated_at": "2019-12-27T18:11:19.117Z",
  "content": "content"
}
```

### List Memories

**GET** `/anthropic/v1/memory_stores/{memory_store_id}/memories`

List Memories

#### Path parameters

- `memory_store_id: string`

  The ID of the memory store to list memories from (`memstore_...`).

#### Query parameters

- `depth: optional number`

  How far below `path_prefix` to list. Defaults to `0`, which lists every memory below the prefix.

  Pass `1` to list only the direct children. Deeper memories are then grouped into `memory_prefix` items.

  format: int32, maximum: 1

- `limit: optional number`

  The maximum number of items to return per page, from 1 to 100. Defaults to 20.

  With `view=full`, a page holds at most 20 items. `memory` and `memory_prefix` items both count toward the limit.

  format: int32

- `page: optional string`

  The `next_page` value from a previous response, to get the next page. Omit it to get the first page.

- `path_prefix: optional string`

  Return only memories whose path starts with this prefix, such as `/notes/`. This value appears in request URLs. Do not include secrets or personally identifiable information.

  Omit it to list the whole store. The prefix must end with `/` and matches whole segments, so `/notes/` matches `/notes/todo.md` but not `/notes-archive/todo.md`.

- `view: optional BetaManagedAgentsMemoryView`

  Whether each memory in the response includes `content`. Defaults to `basic`, which sets it to `null`.

  With `full`, a page holds at most 20 items.

  - `"basic"`

    Return the object with `content` set to `null`. The `content_size_bytes` and `content_sha256` fields remain populated, so sync clients can diff without fetching content.

  - `"full"`

    Return the object with `content` populated. On list endpoints, `view=full` caps `limit` at 20.

#### Headers

- `"anthropic-version": optional string`

  The version of the Claude API you want to use.

  Read more about versioning and our version history [here](https://platform.claude.com/docs/en/api/versioning?sdk=http).

- `"anthropic-beta": optional array of AnthropicBeta`

  This endpoint is in beta: requests must send `managed-agents-2026-04-01` in this header.

  - `string`

  - `"computer-use-2024-10-22"`

  - `"computer-use-2025-01-24"`

  - `"output-128k-2025-02-19"`

  - `"mcp-client-2025-04-04"`

  - `"mcp-client-2025-11-20"`

  - `"dev-full-thinking-2025-05-14"`

  - `"interleaved-thinking-2025-05-14"`

  - `"code-execution-2025-05-22"`

  - `"context-1m-2025-08-07"`

  - `"context-management-2025-06-27"`

  - `"model-context-window-exceeded-2025-08-26"`

  - `"fast-mode-2026-02-01"`

  - `"output-300k-2026-03-24"`

  - `"user-profiles-2026-03-24"`

  - `"user-profiles-2026-08-18"`

  - `"user-profiles-2026-09-04"`

  - `"advisor-tool-2026-03-01"`

  - `"managed-agents-2026-04-01"`

  - `"dreaming-2026-04-21"`

  - `"thinking-token-count-2026-05-13"`

  - `"server-side-fallback-2026-06-01"`

  - `"server-side-fallback-2026-07-01"`

  - `"fallback-credit-2026-06-01"`

  - `"fallback-credit-2026-07-01"`

  - `"agent-memory-2026-07-22"`

  - `"mid-conversation-tool-changes-2026-07-01"`

  - `"compact-2026-01-12"`

  - `"computer-use-2025-11-24"`

  - `"mcp-tunnels-2026-06-22"`

  - `"structured-outputs-2025-11-13"`

  - `"task-budgets-2026-03-13"`

  - `"thinking-display-updates-2026-08-18"`

  - `"mid-conversation-output-config-2026-07-01"`

  - `"thinking-binding-controls-2026-08-01"`

  - `"mid-conversation-system-clear-at-2026-08-21"`

  - `"compact-2026-09-04"`

  - `"inline-tools-2026-09-15"`

  - `"mcp-client-2026-09-15"`

  - `"ce-plugins-2026-09-01"`

  - `"spend-limit-reads-2026-09-26"`

  - `"telemetry-destinations-2026-08-11"`

  - `"webhooks-2026-10-07"`

  - `"admin-user-sign-out-2026-10-08"`

  - `"message-threads-2026-08-12"`

  - `"analytics-usage-cost-2026-08-24"`

  - `"experimental-claude-tag-2026-10-21"`

  - `"admin-ip-allowlist-2026-10-22"`

  - `"ce-claude-code-managed-settings-2026-10-06"`

  - `"ce-connectors-2026-09-16"`

  - `"ce-project-tags-2026-10-09"`

  - `"efs-2026-10-01"`

  - `"google-managed-data-controls-2026-09-01"`

  - `"mcp-client-2026-11-21"`

  - `"platform-efs-attestation-2026-11-05"`

  - `"resumption-2026-10-08"`

  - `"thinking-display-titles-2026-12-01"`

  - `"user-profiles-billing-2026-10-01"`

#### Returns

- `data: optional array of BetaManagedAgentsMemoryListItem`

  One page of results. Each item is either a `memory` object or, when `depth` was set, a `memory_prefix` rollup marker. Items are returned in a stable, server-defined order.

  - `BetaManagedAgentsMemory object`

    A text document at a path inside a memory store.

    `content` is `null` when the response uses `view=basic`. `content_size_bytes` and `content_sha256` are always set, so you can detect changes without fetching the content. To retrieve, update, or delete a memory, pass its ID, which stays the same when its path changes.

    See the [memory guide](https://platform.claude.com/docs/en/managed-agents/memory?sdk=http#view-and-edit-memories) to learn more about working with memories.

    - `type: "memory"`

    - `id: string`

      The unique ID of the memory (`mem_...`). It stays the same when the memory's path changes.

      To retrieve, update, or delete the memory, pass this ID.

    - `content_sha256: string`

      Lowercase hex SHA-256 digest of the UTF-8 `content` bytes (64 characters). The server applies no normalization, so clients can compute the same hash locally for staleness checks and as the value for a `content_sha256` precondition on update. Always populated, regardless of `view`.

    - `content_size_bytes: number`

      The size of the memory's `content` in UTF-8 bytes. It is set regardless of `view`.

      format: int32

    - `created_at: string`

      When this memory was created, in RFC 3339 format.

      format: date-time

    - `memory_store_id: string`

      ID of the memory store this memory belongs to (a `memstore_...` value).

    - `memory_version_id: string`

      The ID of the memory version that holds the memory's current content (`memver_...`).

      Memory versions don't have a flag that marks the latest one. Compare their IDs with this field instead.

      See the [memory guide](https://platform.claude.com/docs/en/managed-agents/memory?sdk=http#audit-memory-changes) to learn more about memory versions.

    - `path: string`

      Hierarchical path of the memory within the store, e.g. `/projects/foo/notes.md`. Always starts with `/`. Paths are case-sensitive and unique within a store. Maximum 1,024 bytes.

    - `updated_at: string`

      When the memory was last changed, in RFC 3339.

      To find out who made the change, look at `created_by` on the memory version that `memory_version_id` references.

      format: date-time

    - `content: optional string or null`

      The memory's UTF-8 text content, or `null` when the response uses `view=basic`.

      The maximum size is 100 kB (102,400 bytes).

  - `BetaManagedAgentsMemoryPrefix object`

    A directory marker that [List Memories](https://platform.claude.com/docs/en/api/beta/memory_stores/memories/list?sdk=http) returns instead of the memories below the requested `depth`.

    It stands for one or more memories whose paths start with `path`. It isn't a stored object and doesn't have an ID. Each marker counts toward the page `limit`.

    - `type: "memory_prefix"`

    - `path: string`

      The rolled-up path prefix, including a trailing `/` (e.g. `/projects/foo/`). Pass this value as `path_prefix` on a subsequent list call to drill into the directory.

- `next_page: optional string or null`

  The value to pass as `page` to get the next page, or `null` if there are no more results.

#### Example

```bash
curl https://bedrock.$AWS_REGION.amazonaws.com/anthropic/v1/memory_stores/$MEMORY_STORE_ID/memories \
    -H 'anthropic-version: 2026-10-21' \
    -H 'anthropic-beta: managed-agents-2026-04-01' \
    --aws-sigv4 "aws:amz:$AWS_REGION:bedrock" \
    --user "$AWS_ACCESS_KEY_ID:$AWS_SECRET_ACCESS_KEY" \
    -H "x-amz-security-token: $AWS_SESSION_TOKEN"
```

##### Response (200)

```json
{
  "data": [
    {
      "id": "mem_011CZkZ9X2dpNyB6YbtxvB6e",
      "content_sha256": "ba7936d94c84d948a2232088f78228f175df6a8353b2d5bc9228eee5794a0024",
      "content_size_bytes": 28,
      "created_at": "2026-03-15T10:00:00Z",
      "memory_store_id": "memstore_01Wf3kQ8tZxB2mVr7HcJ4aNd",
      "memory_version_id": "memver_011CZkZBJq5dWxk9fVLNcPht",
      "path": "/preferences/formatting.md",
      "type": "memory",
      "updated_at": "2026-03-15T10:00:00Z",
      "content": null
    }
  ],
  "next_page": "page_MjAyNS0wNS0xNFQwMDowMDowMFo="
}
```

### Retrieve a Memory

**GET** `/anthropic/v1/memory_stores/{memory_store_id}/memories/{memory_id}`

Retrieve a Memory

#### Path parameters

- `memory_store_id: string`

  The ID of the memory store that holds the memory (`memstore_...`).

- `memory_id: string`

  The ID of the memory to retrieve (`mem_...`).

#### Query parameters

- `view: optional BetaManagedAgentsMemoryView`

  Whether a `memory` or `memory_version` in the response includes its `content`. Defaults to `full` on retrieve operations and to `basic` on list, create, and update operations.

  With `full`, list operations return at most 20 items per page.

  - `"basic"`

    Return the object with `content` set to `null`. The `content_size_bytes` and `content_sha256` fields remain populated, so sync clients can diff without fetching content.

  - `"full"`

    Return the object with `content` populated. On list endpoints, `view=full` caps `limit` at 20.

#### Headers

- `"anthropic-version": optional string`

  The version of the Claude API you want to use.

  Read more about versioning and our version history [here](https://platform.claude.com/docs/en/api/versioning?sdk=http).

- `"anthropic-beta": optional array of AnthropicBeta`

  This endpoint is in beta: requests must send `managed-agents-2026-04-01` in this header.

  - `string`

  - `"computer-use-2024-10-22"`

  - `"computer-use-2025-01-24"`

  - `"output-128k-2025-02-19"`

  - `"mcp-client-2025-04-04"`

  - `"mcp-client-2025-11-20"`

  - `"dev-full-thinking-2025-05-14"`

  - `"interleaved-thinking-2025-05-14"`

  - `"code-execution-2025-05-22"`

  - `"context-1m-2025-08-07"`

  - `"context-management-2025-06-27"`

  - `"model-context-window-exceeded-2025-08-26"`

  - `"fast-mode-2026-02-01"`

  - `"output-300k-2026-03-24"`

  - `"user-profiles-2026-03-24"`

  - `"user-profiles-2026-08-18"`

  - `"user-profiles-2026-09-04"`

  - `"advisor-tool-2026-03-01"`

  - `"managed-agents-2026-04-01"`

  - `"dreaming-2026-04-21"`

  - `"thinking-token-count-2026-05-13"`

  - `"server-side-fallback-2026-06-01"`

  - `"server-side-fallback-2026-07-01"`

  - `"fallback-credit-2026-06-01"`

  - `"fallback-credit-2026-07-01"`

  - `"agent-memory-2026-07-22"`

  - `"mid-conversation-tool-changes-2026-07-01"`

  - `"compact-2026-01-12"`

  - `"computer-use-2025-11-24"`

  - `"mcp-tunnels-2026-06-22"`

  - `"structured-outputs-2025-11-13"`

  - `"task-budgets-2026-03-13"`

  - `"thinking-display-updates-2026-08-18"`

  - `"mid-conversation-output-config-2026-07-01"`

  - `"thinking-binding-controls-2026-08-01"`

  - `"mid-conversation-system-clear-at-2026-08-21"`

  - `"compact-2026-09-04"`

  - `"inline-tools-2026-09-15"`

  - `"mcp-client-2026-09-15"`

  - `"ce-plugins-2026-09-01"`

  - `"spend-limit-reads-2026-09-26"`

  - `"telemetry-destinations-2026-08-11"`

  - `"webhooks-2026-10-07"`

  - `"admin-user-sign-out-2026-10-08"`

  - `"message-threads-2026-08-12"`

  - `"analytics-usage-cost-2026-08-24"`

  - `"experimental-claude-tag-2026-10-21"`

  - `"admin-ip-allowlist-2026-10-22"`

  - `"ce-claude-code-managed-settings-2026-10-06"`

  - `"ce-connectors-2026-09-16"`

  - `"ce-project-tags-2026-10-09"`

  - `"efs-2026-10-01"`

  - `"google-managed-data-controls-2026-09-01"`

  - `"mcp-client-2026-11-21"`

  - `"platform-efs-attestation-2026-11-05"`

  - `"resumption-2026-10-08"`

  - `"thinking-display-titles-2026-12-01"`

  - `"user-profiles-billing-2026-10-01"`

#### Returns

- `BetaManagedAgentsMemory object`

  A text document at a path inside a memory store.

  `content` is `null` when the response uses `view=basic`. `content_size_bytes` and `content_sha256` are always set, so you can detect changes without fetching the content. To retrieve, update, or delete a memory, pass its ID, which stays the same when its path changes.

  See the [memory guide](https://platform.claude.com/docs/en/managed-agents/memory?sdk=http#view-and-edit-memories) to learn more about working with memories.

  - `type: "memory"`

  - `id: string`

    The unique ID of the memory (`mem_...`). It stays the same when the memory's path changes.

    To retrieve, update, or delete the memory, pass this ID.

  - `content_sha256: string`

    Lowercase hex SHA-256 digest of the UTF-8 `content` bytes (64 characters). The server applies no normalization, so clients can compute the same hash locally for staleness checks and as the value for a `content_sha256` precondition on update. Always populated, regardless of `view`.

  - `content_size_bytes: number`

    The size of the memory's `content` in UTF-8 bytes. It is set regardless of `view`.

    format: int32

  - `created_at: string`

    When this memory was created, in RFC 3339 format.

    format: date-time

  - `memory_store_id: string`

    ID of the memory store this memory belongs to (a `memstore_...` value).

  - `memory_version_id: string`

    The ID of the memory version that holds the memory's current content (`memver_...`).

    Memory versions don't have a flag that marks the latest one. Compare their IDs with this field instead.

    See the [memory guide](https://platform.claude.com/docs/en/managed-agents/memory?sdk=http#audit-memory-changes) to learn more about memory versions.

  - `path: string`

    Hierarchical path of the memory within the store, e.g. `/projects/foo/notes.md`. Always starts with `/`. Paths are case-sensitive and unique within a store. Maximum 1,024 bytes.

  - `updated_at: string`

    When the memory was last changed, in RFC 3339.

    To find out who made the change, look at `created_by` on the memory version that `memory_version_id` references.

    format: date-time

  - `content: optional string or null`

    The memory's UTF-8 text content, or `null` when the response uses `view=basic`.

    The maximum size is 100 kB (102,400 bytes).

#### Example

```bash
curl https://bedrock.$AWS_REGION.amazonaws.com/anthropic/v1/memory_stores/$MEMORY_STORE_ID/memories/$MEMORY_ID \
    -H 'anthropic-version: 2026-10-21' \
    -H 'anthropic-beta: managed-agents-2026-04-01' \
    --aws-sigv4 "aws:amz:$AWS_REGION:bedrock" \
    --user "$AWS_ACCESS_KEY_ID:$AWS_SECRET_ACCESS_KEY" \
    -H "x-amz-security-token: $AWS_SESSION_TOKEN"
```

##### Response (200)

```json
{
  "id": "id",
  "content_sha256": "content_sha256",
  "content_size_bytes": 0,
  "created_at": "2019-12-27T18:11:19.117Z",
  "memory_store_id": "memory_store_id",
  "memory_version_id": "memory_version_id",
  "path": "path",
  "type": "memory",
  "updated_at": "2019-12-27T18:11:19.117Z",
  "content": "content"
}
```

### Update a Memory

**POST** `/anthropic/v1/memory_stores/{memory_store_id}/memories/{memory_id}`

Update a Memory

#### Path parameters

- `memory_store_id: string`

  The ID of the memory store that holds the memory (`memstore_...`).

- `memory_id: string`

  The ID of the memory to update (`mem_...`).

#### Query parameters

- `view: optional BetaManagedAgentsMemoryView`

  Whether a `memory` or `memory_version` in the response includes its `content`. Defaults to `full` on retrieve operations and to `basic` on list, create, and update operations.

  With `full`, list operations return at most 20 items per page.

  - `"basic"`

    Return the object with `content` set to `null`. The `content_size_bytes` and `content_sha256` fields remain populated, so sync clients can diff without fetching content.

  - `"full"`

    Return the object with `content` populated. On list endpoints, `view=full` caps `limit` at 20.

#### Headers

- `"anthropic-version": optional string`

  The version of the Claude API you want to use.

  Read more about versioning and our version history [here](https://platform.claude.com/docs/en/api/versioning?sdk=http).

- `"anthropic-beta": optional array of AnthropicBeta`

  This endpoint is in beta: requests must send `managed-agents-2026-04-01` in this header.

  - `string`

  - `"computer-use-2024-10-22"`

  - `"computer-use-2025-01-24"`

  - `"output-128k-2025-02-19"`

  - `"mcp-client-2025-04-04"`

  - `"mcp-client-2025-11-20"`

  - `"dev-full-thinking-2025-05-14"`

  - `"interleaved-thinking-2025-05-14"`

  - `"code-execution-2025-05-22"`

  - `"context-1m-2025-08-07"`

  - `"context-management-2025-06-27"`

  - `"model-context-window-exceeded-2025-08-26"`

  - `"fast-mode-2026-02-01"`

  - `"output-300k-2026-03-24"`

  - `"user-profiles-2026-03-24"`

  - `"user-profiles-2026-08-18"`

  - `"user-profiles-2026-09-04"`

  - `"advisor-tool-2026-03-01"`

  - `"managed-agents-2026-04-01"`

  - `"dreaming-2026-04-21"`

  - `"thinking-token-count-2026-05-13"`

  - `"server-side-fallback-2026-06-01"`

  - `"server-side-fallback-2026-07-01"`

  - `"fallback-credit-2026-06-01"`

  - `"fallback-credit-2026-07-01"`

  - `"agent-memory-2026-07-22"`

  - `"mid-conversation-tool-changes-2026-07-01"`

  - `"compact-2026-01-12"`

  - `"computer-use-2025-11-24"`

  - `"mcp-tunnels-2026-06-22"`

  - `"structured-outputs-2025-11-13"`

  - `"task-budgets-2026-03-13"`

  - `"thinking-display-updates-2026-08-18"`

  - `"mid-conversation-output-config-2026-07-01"`

  - `"thinking-binding-controls-2026-08-01"`

  - `"mid-conversation-system-clear-at-2026-08-21"`

  - `"compact-2026-09-04"`

  - `"inline-tools-2026-09-15"`

  - `"mcp-client-2026-09-15"`

  - `"ce-plugins-2026-09-01"`

  - `"spend-limit-reads-2026-09-26"`

  - `"telemetry-destinations-2026-08-11"`

  - `"webhooks-2026-10-07"`

  - `"admin-user-sign-out-2026-10-08"`

  - `"message-threads-2026-08-12"`

  - `"analytics-usage-cost-2026-08-24"`

  - `"experimental-claude-tag-2026-10-21"`

  - `"admin-ip-allowlist-2026-10-22"`

  - `"ce-claude-code-managed-settings-2026-10-06"`

  - `"ce-connectors-2026-09-16"`

  - `"ce-project-tags-2026-10-09"`

  - `"efs-2026-10-01"`

  - `"google-managed-data-controls-2026-09-01"`

  - `"mcp-client-2026-11-21"`

  - `"platform-efs-attestation-2026-11-05"`

  - `"resumption-2026-10-08"`

  - `"thinking-display-titles-2026-12-01"`

  - `"user-profiles-billing-2026-10-01"`

#### Body parameters

- `content: optional string or null`

  New UTF-8 text content for the memory. Maximum 100 kB (102,400 bytes). Omit to leave the content unchanged (e.g., for a rename-only update).

- `path: optional string or null`

  The new path of the memory, which renames it. Omit it to keep the current path.

  The memory keeps its `id`. A path starts with `/` and has 1 to 20 segments. A segment can't be empty and can't be `.` or `..`. A path can't contain control characters, format characters, or the line and paragraph separators U+2028 and U+2029. It must be in Unicode Normalization Form C and at most 1,024 bytes long. Paths are case-sensitive.

  minLength: 2, maxLength: 1024, pattern: ^(/[^/ ]+)+$

- `precondition: optional BetaManagedAgentsPrecondition`

  The condition that the memory must meet for the update to apply. Omit it to update unconditionally.

  If the condition fails, the request fails with HTTP status 409.

  - `type: "content_sha256"`

  - `content_sha256: optional string`

    Expected `content_sha256` of the stored memory (64 lowercase hexadecimal characters). Typically the `content_sha256` returned by a prior read or list call. Because the server applies no content normalization, clients can also compute this locally as the SHA-256 of the UTF-8 content bytes.

    pattern: ^[a-f0-9]{64}$

#### Returns

- `BetaManagedAgentsMemory object`

  A text document at a path inside a memory store.

  `content` is `null` when the response uses `view=basic`. `content_size_bytes` and `content_sha256` are always set, so you can detect changes without fetching the content. To retrieve, update, or delete a memory, pass its ID, which stays the same when its path changes.

  See the [memory guide](https://platform.claude.com/docs/en/managed-agents/memory?sdk=http#view-and-edit-memories) to learn more about working with memories.

  - `type: "memory"`

  - `id: string`

    The unique ID of the memory (`mem_...`). It stays the same when the memory's path changes.

    To retrieve, update, or delete the memory, pass this ID.

  - `content_sha256: string`

    Lowercase hex SHA-256 digest of the UTF-8 `content` bytes (64 characters). The server applies no normalization, so clients can compute the same hash locally for staleness checks and as the value for a `content_sha256` precondition on update. Always populated, regardless of `view`.

  - `content_size_bytes: number`

    The size of the memory's `content` in UTF-8 bytes. It is set regardless of `view`.

    format: int32

  - `created_at: string`

    When this memory was created, in RFC 3339 format.

    format: date-time

  - `memory_store_id: string`

    ID of the memory store this memory belongs to (a `memstore_...` value).

  - `memory_version_id: string`

    The ID of the memory version that holds the memory's current content (`memver_...`).

    Memory versions don't have a flag that marks the latest one. Compare their IDs with this field instead.

    See the [memory guide](https://platform.claude.com/docs/en/managed-agents/memory?sdk=http#audit-memory-changes) to learn more about memory versions.

  - `path: string`

    Hierarchical path of the memory within the store, e.g. `/projects/foo/notes.md`. Always starts with `/`. Paths are case-sensitive and unique within a store. Maximum 1,024 bytes.

  - `updated_at: string`

    When the memory was last changed, in RFC 3339.

    To find out who made the change, look at `created_by` on the memory version that `memory_version_id` references.

    format: date-time

  - `content: optional string or null`

    The memory's UTF-8 text content, or `null` when the response uses `view=basic`.

    The maximum size is 100 kB (102,400 bytes).

#### Example

```bash
curl https://bedrock.$AWS_REGION.amazonaws.com/anthropic/v1/memory_stores/$MEMORY_STORE_ID/memories/$MEMORY_ID \
    -H 'Content-Type: application/json' \
    -H 'anthropic-version: 2026-10-21' \
    -H 'anthropic-beta: managed-agents-2026-04-01' \
    --aws-sigv4 "aws:amz:$AWS_REGION:bedrock" \
    --user "$AWS_ACCESS_KEY_ID:$AWS_SECRET_ACCESS_KEY" \
    -H "x-amz-security-token: $AWS_SESSION_TOKEN" \
    -d '{}'
```

##### Response (200)

```json
{
  "id": "id",
  "content_sha256": "content_sha256",
  "content_size_bytes": 0,
  "created_at": "2019-12-27T18:11:19.117Z",
  "memory_store_id": "memory_store_id",
  "memory_version_id": "memory_version_id",
  "path": "path",
  "type": "memory",
  "updated_at": "2019-12-27T18:11:19.117Z",
  "content": "content"
}
```

### Delete a Memory

**DELETE** `/anthropic/v1/memory_stores/{memory_store_id}/memories/{memory_id}`

Delete a Memory

#### Path parameters

- `memory_store_id: string`

  The ID of the memory store that holds the memory (`memstore_...`).

- `memory_id: string`

  The ID of the memory to delete (`mem_...`).

#### Query parameters

- `expected_content_sha256: optional string`

  Delete the memory only if its current `content_sha256` equals this value, given as 64 lowercase hexadecimal characters. Omit it to delete unconditionally. If the hashes differ, the request fails with HTTP status 409 and nothing is deleted.

#### Headers

- `"anthropic-version": optional string`

  The version of the Claude API you want to use.

  Read more about versioning and our version history [here](https://platform.claude.com/docs/en/api/versioning?sdk=http).

- `"anthropic-beta": optional array of AnthropicBeta`

  This endpoint is in beta: requests must send `managed-agents-2026-04-01` in this header.

  - `string`

  - `"computer-use-2024-10-22"`

  - `"computer-use-2025-01-24"`

  - `"output-128k-2025-02-19"`

  - `"mcp-client-2025-04-04"`

  - `"mcp-client-2025-11-20"`

  - `"dev-full-thinking-2025-05-14"`

  - `"interleaved-thinking-2025-05-14"`

  - `"code-execution-2025-05-22"`

  - `"context-1m-2025-08-07"`

  - `"context-management-2025-06-27"`

  - `"model-context-window-exceeded-2025-08-26"`

  - `"fast-mode-2026-02-01"`

  - `"output-300k-2026-03-24"`

  - `"user-profiles-2026-03-24"`

  - `"user-profiles-2026-08-18"`

  - `"user-profiles-2026-09-04"`

  - `"advisor-tool-2026-03-01"`

  - `"managed-agents-2026-04-01"`

  - `"dreaming-2026-04-21"`

  - `"thinking-token-count-2026-05-13"`

  - `"server-side-fallback-2026-06-01"`

  - `"server-side-fallback-2026-07-01"`

  - `"fallback-credit-2026-06-01"`

  - `"fallback-credit-2026-07-01"`

  - `"agent-memory-2026-07-22"`

  - `"mid-conversation-tool-changes-2026-07-01"`

  - `"compact-2026-01-12"`

  - `"computer-use-2025-11-24"`

  - `"mcp-tunnels-2026-06-22"`

  - `"structured-outputs-2025-11-13"`

  - `"task-budgets-2026-03-13"`

  - `"thinking-display-updates-2026-08-18"`

  - `"mid-conversation-output-config-2026-07-01"`

  - `"thinking-binding-controls-2026-08-01"`

  - `"mid-conversation-system-clear-at-2026-08-21"`

  - `"compact-2026-09-04"`

  - `"inline-tools-2026-09-15"`

  - `"mcp-client-2026-09-15"`

  - `"ce-plugins-2026-09-01"`

  - `"spend-limit-reads-2026-09-26"`

  - `"telemetry-destinations-2026-08-11"`

  - `"webhooks-2026-10-07"`

  - `"admin-user-sign-out-2026-10-08"`

  - `"message-threads-2026-08-12"`

  - `"analytics-usage-cost-2026-08-24"`

  - `"experimental-claude-tag-2026-10-21"`

  - `"admin-ip-allowlist-2026-10-22"`

  - `"ce-claude-code-managed-settings-2026-10-06"`

  - `"ce-connectors-2026-09-16"`

  - `"ce-project-tags-2026-10-09"`

  - `"efs-2026-10-01"`

  - `"google-managed-data-controls-2026-09-01"`

  - `"mcp-client-2026-11-21"`

  - `"platform-efs-attestation-2026-11-05"`

  - `"resumption-2026-10-08"`

  - `"thinking-display-titles-2026-12-01"`

  - `"user-profiles-billing-2026-10-01"`

#### Returns

- `BetaManagedAgentsDeletedMemory object`

  The confirmation that [Delete a Memory](https://platform.claude.com/docs/en/api/beta/memory_stores/memories/delete?sdk=http) returns.

  Deleting a memory doesn't delete its versions. [List Memory Versions](https://platform.claude.com/docs/en/api/beta/memory_stores/memory_versions/list?sdk=http) returns them while they are retained: each version is kept for at least the version retention period after it was written, unless the store itself is deleted.

  See the [memory guide](https://platform.claude.com/docs/en/managed-agents/memory?sdk=http#audit-memory-changes) to learn more about how long versions are kept.

  - `type: "memory_deleted"`

  - `memory_id: string`

    ID of the deleted memory (a `mem_...` value).

  - `id: string`

    **Deprecated**: Use `memory_id` instead.

    ID of the deleted memory (a `mem_...` value).

#### Example

```bash
curl https://bedrock.$AWS_REGION.amazonaws.com/anthropic/v1/memory_stores/$MEMORY_STORE_ID/memories/$MEMORY_ID \
    -X DELETE \
    -H 'anthropic-version: 2026-10-21' \
    -H 'anthropic-beta: managed-agents-2026-04-01' \
    --aws-sigv4 "aws:amz:$AWS_REGION:bedrock" \
    --user "$AWS_ACCESS_KEY_ID:$AWS_SECRET_ACCESS_KEY" \
    -H "x-amz-security-token: $AWS_SESSION_TOKEN"
```

##### Response (200)

```json
{
  "id": "id",
  "memory_id": "memory_id",
  "type": "memory_deleted"
}
```

## Bedrock › Memory Stores › Memory Versions

### List Memory Versions

**GET** `/anthropic/v1/memory_stores/{memory_store_id}/memory_versions`

List Memory Versions

#### Path parameters

- `memory_store_id: string`

  The ID of the memory store whose version history to list (`memstore_...`).

#### Query parameters

- `"created_at[gte]": optional string`

  Return versions created at or after this time (inclusive).

  format: date-time

- `"created_at[lte]": optional string`

  Return versions created at or before this time (inclusive).

  format: date-time

- `created_by_me: optional boolean`

  When true, returns only versions that the caller wrote through the API. Default: false.

- `limit: optional number`

  The maximum number of versions to return per page, from 1 to 100. Defaults to 20. With `view=full`, a page holds at most 20 versions.

  format: int32

- `memory_id: optional string`

  Return only versions of the memory with this ID (`mem_...`). The filter follows renames and still works after the memory is deleted.

- `operation: optional BetaManagedAgentsMemoryVersionOperation`

  Return only versions that record this kind of change.

  - `"created"`

    The memory was created. The first version in any memory's lineage.

  - `"modified"`

    The memory's `content`, `path`, or both were changed via update. Writes the agent makes through the filesystem mount also appear as `modified`.

  - `"deleted"`

    The memory was deleted. The `content`, `content_size_bytes`, and `content_sha256` fields are `null` on this version. The preceding version, while it is retained, records the deleted content's size and hash.

- `page: optional string`

  Opaque pagination cursor from a previous response.

- `session_id: optional string`

  Return only versions that an agent of the session with this ID wrote.

- `session_thread_id: optional string`

  Return only versions that the agent of the thread with this ID wrote.

- `tool_use_id: optional string`

  Return only the version that the tool call with this `agent.tool_use` event ID appended, if it appended one.

- `view: optional BetaManagedAgentsMemoryView`

  Whether a `memory` or `memory_version` in the response includes its `content`. Defaults to `full` on retrieve operations and to `basic` on list, create, and update operations.

  With `full`, list operations return at most 20 items per page.

  - `"basic"`

    Return the object with `content` set to `null`. The `content_size_bytes` and `content_sha256` fields remain populated, so sync clients can diff without fetching content.

  - `"full"`

    Return the object with `content` populated. On list endpoints, `view=full` caps `limit` at 20.

#### Headers

- `"anthropic-version": optional string`

  The version of the Claude API you want to use.

  Read more about versioning and our version history [here](https://platform.claude.com/docs/en/api/versioning?sdk=http).

- `"anthropic-beta": optional array of AnthropicBeta`

  This endpoint is in beta: requests must send `managed-agents-2026-04-01` in this header.

  - `string`

  - `"computer-use-2024-10-22"`

  - `"computer-use-2025-01-24"`

  - `"output-128k-2025-02-19"`

  - `"mcp-client-2025-04-04"`

  - `"mcp-client-2025-11-20"`

  - `"dev-full-thinking-2025-05-14"`

  - `"interleaved-thinking-2025-05-14"`

  - `"code-execution-2025-05-22"`

  - `"context-1m-2025-08-07"`

  - `"context-management-2025-06-27"`

  - `"model-context-window-exceeded-2025-08-26"`

  - `"fast-mode-2026-02-01"`

  - `"output-300k-2026-03-24"`

  - `"user-profiles-2026-03-24"`

  - `"user-profiles-2026-08-18"`

  - `"user-profiles-2026-09-04"`

  - `"advisor-tool-2026-03-01"`

  - `"managed-agents-2026-04-01"`

  - `"dreaming-2026-04-21"`

  - `"thinking-token-count-2026-05-13"`

  - `"server-side-fallback-2026-06-01"`

  - `"server-side-fallback-2026-07-01"`

  - `"fallback-credit-2026-06-01"`

  - `"fallback-credit-2026-07-01"`

  - `"agent-memory-2026-07-22"`

  - `"mid-conversation-tool-changes-2026-07-01"`

  - `"compact-2026-01-12"`

  - `"computer-use-2025-11-24"`

  - `"mcp-tunnels-2026-06-22"`

  - `"structured-outputs-2025-11-13"`

  - `"task-budgets-2026-03-13"`

  - `"thinking-display-updates-2026-08-18"`

  - `"mid-conversation-output-config-2026-07-01"`

  - `"thinking-binding-controls-2026-08-01"`

  - `"mid-conversation-system-clear-at-2026-08-21"`

  - `"compact-2026-09-04"`

  - `"inline-tools-2026-09-15"`

  - `"mcp-client-2026-09-15"`

  - `"ce-plugins-2026-09-01"`

  - `"spend-limit-reads-2026-09-26"`

  - `"telemetry-destinations-2026-08-11"`

  - `"webhooks-2026-10-07"`

  - `"admin-user-sign-out-2026-10-08"`

  - `"message-threads-2026-08-12"`

  - `"analytics-usage-cost-2026-08-24"`

  - `"experimental-claude-tag-2026-10-21"`

  - `"admin-ip-allowlist-2026-10-22"`

  - `"ce-claude-code-managed-settings-2026-10-06"`

  - `"ce-connectors-2026-09-16"`

  - `"ce-project-tags-2026-10-09"`

  - `"efs-2026-10-01"`

  - `"google-managed-data-controls-2026-09-01"`

  - `"mcp-client-2026-11-21"`

  - `"platform-efs-attestation-2026-11-05"`

  - `"resumption-2026-10-08"`

  - `"thinking-display-titles-2026-12-01"`

  - `"user-profiles-billing-2026-10-01"`

#### Returns

- `data: array of BetaManagedAgentsBedrockMemoryVersion`

  Memory versions on this page, newest first.

  - `type: "memory_version"`

  - `id: string`

    Unique identifier for this version (a `memver_...` value).

    pattern: ^memver_(local_)?[0-9A-Za-z]{24}$

  - `content: string or null`

    The memory's UTF-8 text content as of this version. `null` when `view=basic`, when `operation` is `deleted`, or when redacted.

  - `content_sha256: string or null`

    Lowercase hex SHA-256 digest of `content` as of this version (64 characters). `null` when `operation` is `deleted` or when redacted.

  - `content_size_bytes: number or null`

    Size of `content` in bytes as of this version. `null` when `operation` is `deleted` or when redacted.

    format: int32

  - `created_at: string`

    When this version was written.

    format: date-time

  - `created_by: BetaManagedAgentsBedrockMemoryActor`

    Who made this change to the memory. Redacting the version doesn't change this field.

    - `BetaManagedAgentsBedrockSessionActor object`

      A write that an agent made through a memory tool.

      - `type: "session_actor"`

      - `session_id: string`

        ID of the session (`sesn_...`).

      - `session_thread_id: string`

        ID of the thread whose agent made the call (`sthr_...`).

        pattern: ^sthr_(local_)?01[1-9A-HJ-NP-Za-km-z]{22}$

      - `tool_use_id: string`

        The `id` of the call's `agent.tool_use` event (`sevt_...`).

        pattern: ^sevt_(local_)?01[1-9A-HJ-NP-Za-km-z]{22}$

    - `BetaManagedAgentsPersonActor object`

      A person who signed in through an identity provider.

      - `type: "person_actor"`

      - `issuer: string`

        The person's identity provider.

        maxLength: 512

      - `subject: string`

        The person's subject at that identity provider.

        maxLength: 1024

    - `BetaManagedAgentsRoleActor object`

      An IAM role.

      - `type: "role_actor"`

      - `arn: string`

        The IAM role's ARN.

        maxLength: 768

      - `role_id: string`

        The IAM role's unique ID.

        maxLength: 128

    - `BetaManagedAgentsIAMUserActor object`

      An IAM user.

      - `type: "iam_user_actor"`

      - `arn: string`

        The IAM user's ARN at the time of the request. Renaming the user changes its ARN and not its ID.

        maxLength: 768

      - `iam_user_id: string`

        The IAM user's unique ID.

        maxLength: 128

    - `BetaManagedAgentsRootUserActor object`

      The root user of an AWS account.

      - `type: "root_user_actor"`

      - `arn: string`

        The root user's ARN.

        maxLength: 768

  - `memory_id: string`

    The ID of the memory that this version belongs to (`mem_...`). It stays valid as a filter after the memory is deleted.

    pattern: ^mem_(local_)?[0-9A-Za-z]{24}$

  - `memory_store_id: string`

    ID of the memory store this version belongs to (a `memstore_...` value).

    pattern: ^memstore_(local_)?[0-9A-Za-z]{24}$

  - `operation: BetaManagedAgentsMemoryVersionOperation`

    The kind of change this version records: `created`, `modified`, or `deleted`.

    - `"created"`

      The memory was created. The first version in any memory's lineage.

    - `"modified"`

      The memory's `content`, `path`, or both were changed via update. Writes the agent makes through the filesystem mount also appear as `modified`.

    - `"deleted"`

      The memory was deleted. The `content`, `content_size_bytes`, and `content_sha256` fields are `null` on this version. The preceding version, while it is retained, records the deleted content's size and hash.

  - `path: string or null`

    The memory's path at the time of this write. `null` when redacted.

  - `redacted_at: string or null`

    When the version was redacted, or `null` if it hasn't been.

    format: date-time

  - `redacted_by: BetaManagedAgentsCallerIdentity or null`

    The caller that redacted this version, or `null` if it has not been redacted. Never a session: no memory tool redacts.

    - `BetaManagedAgentsPersonActor object`

      A person who signed in through an identity provider.

    - `BetaManagedAgentsRoleActor object`

      An IAM role.

    - `BetaManagedAgentsIAMUserActor object`

      An IAM user.

    - `BetaManagedAgentsRootUserActor object`

      The root user of an AWS account.

- `next_page: string or null`

  Opaque cursor for the next page, or `null` if there are no more results.

  pattern: ^page_[A-Za-z0-9_-]+$

#### Example

```bash
curl https://bedrock.$AWS_REGION.amazonaws.com/anthropic/v1/memory_stores/$MEMORY_STORE_ID/memory_versions \
    -H 'anthropic-version: 2026-10-21' \
    -H 'anthropic-beta: managed-agents-2026-04-01' \
    --aws-sigv4 "aws:amz:$AWS_REGION:bedrock" \
    --user "$AWS_ACCESS_KEY_ID:$AWS_SECRET_ACCESS_KEY" \
    -H "x-amz-security-token: $AWS_SESSION_TOKEN"
```

##### Response (200)

```json
{
  "data": [
    {
      "id": "memver_011CZkZBJq5dWxk9fVLNcPht",
      "content": null,
      "content_sha256": "ba7936d94c84d948a2232088f78228f175df6a8353b2d5bc9228eee5794a0024",
      "content_size_bytes": 28,
      "created_at": "2026-03-15T10:00:00Z",
      "created_by": {
        "session_id": "sesn_011CZkZAtmR3yMPDzynEDxu7",
        "session_thread_id": "sthr_011CZkZVWa6oJjw1rgXZpnBt",
        "tool_use_id": "sevt_011CZkZHLu7fYzm1hXNPeRjv",
        "type": "session_actor"
      },
      "memory_id": "mem_011CZkZ9X2dpNyB6YbtxvB6e",
      "memory_store_id": "memstore_01Wf3kQ8tZxB2mVr7HcJ4aNd",
      "operation": "created",
      "path": "/preferences/formatting.md",
      "redacted_at": null,
      "redacted_by": null,
      "type": "memory_version"
    }
  ],
  "next_page": "page_N"
}
```

### Retrieve a Memory Version

**GET** `/anthropic/v1/memory_stores/{memory_store_id}/memory_versions/{memory_version_id}`

Retrieve a Memory Version

#### Path parameters

- `memory_store_id: string`

  The ID of the memory store that holds the version (`memstore_...`).

- `memory_version_id: string`

  The ID of the memory version to retrieve (`memver_...`).

#### Query parameters

- `view: optional BetaManagedAgentsMemoryView`

  Whether a `memory` or `memory_version` in the response includes its `content`. Defaults to `full` on retrieve operations and to `basic` on list, create, and update operations.

  With `full`, list operations return at most 20 items per page.

  - `"basic"`

    Return the object with `content` set to `null`. The `content_size_bytes` and `content_sha256` fields remain populated, so sync clients can diff without fetching content.

  - `"full"`

    Return the object with `content` populated. On list endpoints, `view=full` caps `limit` at 20.

#### Headers

- `"anthropic-version": optional string`

  The version of the Claude API you want to use.

  Read more about versioning and our version history [here](https://platform.claude.com/docs/en/api/versioning?sdk=http).

- `"anthropic-beta": optional array of AnthropicBeta`

  This endpoint is in beta: requests must send `managed-agents-2026-04-01` in this header.

  - `string`

  - `"computer-use-2024-10-22"`

  - `"computer-use-2025-01-24"`

  - `"output-128k-2025-02-19"`

  - `"mcp-client-2025-04-04"`

  - `"mcp-client-2025-11-20"`

  - `"dev-full-thinking-2025-05-14"`

  - `"interleaved-thinking-2025-05-14"`

  - `"code-execution-2025-05-22"`

  - `"context-1m-2025-08-07"`

  - `"context-management-2025-06-27"`

  - `"model-context-window-exceeded-2025-08-26"`

  - `"fast-mode-2026-02-01"`

  - `"output-300k-2026-03-24"`

  - `"user-profiles-2026-03-24"`

  - `"user-profiles-2026-08-18"`

  - `"user-profiles-2026-09-04"`

  - `"advisor-tool-2026-03-01"`

  - `"managed-agents-2026-04-01"`

  - `"dreaming-2026-04-21"`

  - `"thinking-token-count-2026-05-13"`

  - `"server-side-fallback-2026-06-01"`

  - `"server-side-fallback-2026-07-01"`

  - `"fallback-credit-2026-06-01"`

  - `"fallback-credit-2026-07-01"`

  - `"agent-memory-2026-07-22"`

  - `"mid-conversation-tool-changes-2026-07-01"`

  - `"compact-2026-01-12"`

  - `"computer-use-2025-11-24"`

  - `"mcp-tunnels-2026-06-22"`

  - `"structured-outputs-2025-11-13"`

  - `"task-budgets-2026-03-13"`

  - `"thinking-display-updates-2026-08-18"`

  - `"mid-conversation-output-config-2026-07-01"`

  - `"thinking-binding-controls-2026-08-01"`

  - `"mid-conversation-system-clear-at-2026-08-21"`

  - `"compact-2026-09-04"`

  - `"inline-tools-2026-09-15"`

  - `"mcp-client-2026-09-15"`

  - `"ce-plugins-2026-09-01"`

  - `"spend-limit-reads-2026-09-26"`

  - `"telemetry-destinations-2026-08-11"`

  - `"webhooks-2026-10-07"`

  - `"admin-user-sign-out-2026-10-08"`

  - `"message-threads-2026-08-12"`

  - `"analytics-usage-cost-2026-08-24"`

  - `"experimental-claude-tag-2026-10-21"`

  - `"admin-ip-allowlist-2026-10-22"`

  - `"ce-claude-code-managed-settings-2026-10-06"`

  - `"ce-connectors-2026-09-16"`

  - `"ce-project-tags-2026-10-09"`

  - `"efs-2026-10-01"`

  - `"google-managed-data-controls-2026-09-01"`

  - `"mcp-client-2026-11-21"`

  - `"platform-efs-attestation-2026-11-05"`

  - `"resumption-2026-10-08"`

  - `"thinking-display-titles-2026-12-01"`

  - `"user-profiles-billing-2026-10-01"`

#### Returns

- `BetaManagedAgentsBedrockMemoryVersion object`

  One entry in a memory's history on Amazon Bedrock, recording a single change and who made it.

  Every change to a memory adds one version, whether it came through the API or through a memory tool. Retrieving a redacted version succeeds, with `content`, `path`, `content_size_bytes`, and `content_sha256` set to `null`. Check `redacted_at` to find out whether a version was redacted.

  - `type: "memory_version"`

  - `id: string`

    Unique identifier for this version (a `memver_...` value).

    pattern: ^memver_(local_)?[0-9A-Za-z]{24}$

  - `content: string or null`

    The memory's UTF-8 text content as of this version. `null` when `view=basic`, when `operation` is `deleted`, or when redacted.

  - `content_sha256: string or null`

    Lowercase hex SHA-256 digest of `content` as of this version (64 characters). `null` when `operation` is `deleted` or when redacted.

  - `content_size_bytes: number or null`

    Size of `content` in bytes as of this version. `null` when `operation` is `deleted` or when redacted.

    format: int32

  - `created_at: string`

    When this version was written.

    format: date-time

  - `created_by: BetaManagedAgentsBedrockMemoryActor`

    Who made this change to the memory. Redacting the version doesn't change this field.

    - `BetaManagedAgentsBedrockSessionActor object`

      A write that an agent made through a memory tool.

      - `type: "session_actor"`

      - `session_id: string`

        ID of the session (`sesn_...`).

      - `session_thread_id: string`

        ID of the thread whose agent made the call (`sthr_...`).

        pattern: ^sthr_(local_)?01[1-9A-HJ-NP-Za-km-z]{22}$

      - `tool_use_id: string`

        The `id` of the call's `agent.tool_use` event (`sevt_...`).

        pattern: ^sevt_(local_)?01[1-9A-HJ-NP-Za-km-z]{22}$

    - `BetaManagedAgentsPersonActor object`

      A person who signed in through an identity provider.

      - `type: "person_actor"`

      - `issuer: string`

        The person's identity provider.

        maxLength: 512

      - `subject: string`

        The person's subject at that identity provider.

        maxLength: 1024

    - `BetaManagedAgentsRoleActor object`

      An IAM role.

      - `type: "role_actor"`

      - `arn: string`

        The IAM role's ARN.

        maxLength: 768

      - `role_id: string`

        The IAM role's unique ID.

        maxLength: 128

    - `BetaManagedAgentsIAMUserActor object`

      An IAM user.

      - `type: "iam_user_actor"`

      - `arn: string`

        The IAM user's ARN at the time of the request. Renaming the user changes its ARN and not its ID.

        maxLength: 768

      - `iam_user_id: string`

        The IAM user's unique ID.

        maxLength: 128

    - `BetaManagedAgentsRootUserActor object`

      The root user of an AWS account.

      - `type: "root_user_actor"`

      - `arn: string`

        The root user's ARN.

        maxLength: 768

  - `memory_id: string`

    The ID of the memory that this version belongs to (`mem_...`). It stays valid as a filter after the memory is deleted.

    pattern: ^mem_(local_)?[0-9A-Za-z]{24}$

  - `memory_store_id: string`

    ID of the memory store this version belongs to (a `memstore_...` value).

    pattern: ^memstore_(local_)?[0-9A-Za-z]{24}$

  - `operation: BetaManagedAgentsMemoryVersionOperation`

    The kind of change this version records: `created`, `modified`, or `deleted`.

    - `"created"`

      The memory was created. The first version in any memory's lineage.

    - `"modified"`

      The memory's `content`, `path`, or both were changed via update. Writes the agent makes through the filesystem mount also appear as `modified`.

    - `"deleted"`

      The memory was deleted. The `content`, `content_size_bytes`, and `content_sha256` fields are `null` on this version. The preceding version, while it is retained, records the deleted content's size and hash.

  - `path: string or null`

    The memory's path at the time of this write. `null` when redacted.

  - `redacted_at: string or null`

    When the version was redacted, or `null` if it hasn't been.

    format: date-time

  - `redacted_by: BetaManagedAgentsCallerIdentity or null`

    The caller that redacted this version, or `null` if it has not been redacted. Never a session: no memory tool redacts.

    - `BetaManagedAgentsPersonActor object`

      A person who signed in through an identity provider.

    - `BetaManagedAgentsRoleActor object`

      An IAM role.

    - `BetaManagedAgentsIAMUserActor object`

      An IAM user.

    - `BetaManagedAgentsRootUserActor object`

      The root user of an AWS account.

#### Example

```bash
curl https://bedrock.$AWS_REGION.amazonaws.com/anthropic/v1/memory_stores/$MEMORY_STORE_ID/memory_versions/$MEMORY_VERSION_ID \
    -H 'anthropic-version: 2026-10-21' \
    -H 'anthropic-beta: managed-agents-2026-04-01' \
    --aws-sigv4 "aws:amz:$AWS_REGION:bedrock" \
    --user "$AWS_ACCESS_KEY_ID:$AWS_SECRET_ACCESS_KEY" \
    -H "x-amz-security-token: $AWS_SESSION_TOKEN"
```

##### Response (200)

```json
{
  "id": "memver_011CZkZBJq5dWxk9fVLNcPht",
  "content": null,
  "content_sha256": "ba7936d94c84d948a2232088f78228f175df6a8353b2d5bc9228eee5794a0024",
  "content_size_bytes": 28,
  "created_at": "2026-03-15T10:00:00Z",
  "created_by": {
    "session_id": "sesn_011CZkZAtmR3yMPDzynEDxu7",
    "session_thread_id": "sthr_011CZkZVWa6oJjw1rgXZpnBt",
    "tool_use_id": "sevt_011CZkZHLu7fYzm1hXNPeRjv",
    "type": "session_actor"
  },
  "memory_id": "mem_011CZkZ9X2dpNyB6YbtxvB6e",
  "memory_store_id": "memstore_01Wf3kQ8tZxB2mVr7HcJ4aNd",
  "operation": "created",
  "path": "/preferences/formatting.md",
  "redacted_at": null,
  "redacted_by": null,
  "type": "memory_version"
}
```

### Redact a Memory Version

**POST** `/anthropic/v1/memory_stores/{memory_store_id}/memory_versions/{memory_version_id}/redact`

Redact a Memory Version

#### Path parameters

- `memory_store_id: string`

  The ID of the memory store that holds the version (`memstore_...`).

- `memory_version_id: string`

  The ID of the memory version to redact (`memver_...`).

#### Headers

- `"anthropic-version": optional string`

  The version of the Claude API you want to use.

  Read more about versioning and our version history [here](https://platform.claude.com/docs/en/api/versioning?sdk=http).

- `"anthropic-beta": optional array of AnthropicBeta`

  This endpoint is in beta: requests must send `managed-agents-2026-04-01` in this header.

  - `string`

  - `"computer-use-2024-10-22"`

  - `"computer-use-2025-01-24"`

  - `"output-128k-2025-02-19"`

  - `"mcp-client-2025-04-04"`

  - `"mcp-client-2025-11-20"`

  - `"dev-full-thinking-2025-05-14"`

  - `"interleaved-thinking-2025-05-14"`

  - `"code-execution-2025-05-22"`

  - `"context-1m-2025-08-07"`

  - `"context-management-2025-06-27"`

  - `"model-context-window-exceeded-2025-08-26"`

  - `"fast-mode-2026-02-01"`

  - `"output-300k-2026-03-24"`

  - `"user-profiles-2026-03-24"`

  - `"user-profiles-2026-08-18"`

  - `"user-profiles-2026-09-04"`

  - `"advisor-tool-2026-03-01"`

  - `"managed-agents-2026-04-01"`

  - `"dreaming-2026-04-21"`

  - `"thinking-token-count-2026-05-13"`

  - `"server-side-fallback-2026-06-01"`

  - `"server-side-fallback-2026-07-01"`

  - `"fallback-credit-2026-06-01"`

  - `"fallback-credit-2026-07-01"`

  - `"agent-memory-2026-07-22"`

  - `"mid-conversation-tool-changes-2026-07-01"`

  - `"compact-2026-01-12"`

  - `"computer-use-2025-11-24"`

  - `"mcp-tunnels-2026-06-22"`

  - `"structured-outputs-2025-11-13"`

  - `"task-budgets-2026-03-13"`

  - `"thinking-display-updates-2026-08-18"`

  - `"mid-conversation-output-config-2026-07-01"`

  - `"thinking-binding-controls-2026-08-01"`

  - `"mid-conversation-system-clear-at-2026-08-21"`

  - `"compact-2026-09-04"`

  - `"inline-tools-2026-09-15"`

  - `"mcp-client-2026-09-15"`

  - `"ce-plugins-2026-09-01"`

  - `"spend-limit-reads-2026-09-26"`

  - `"telemetry-destinations-2026-08-11"`

  - `"webhooks-2026-10-07"`

  - `"admin-user-sign-out-2026-10-08"`

  - `"message-threads-2026-08-12"`

  - `"analytics-usage-cost-2026-08-24"`

  - `"experimental-claude-tag-2026-10-21"`

  - `"admin-ip-allowlist-2026-10-22"`

  - `"ce-claude-code-managed-settings-2026-10-06"`

  - `"ce-connectors-2026-09-16"`

  - `"ce-project-tags-2026-10-09"`

  - `"efs-2026-10-01"`

  - `"google-managed-data-controls-2026-09-01"`

  - `"mcp-client-2026-11-21"`

  - `"platform-efs-attestation-2026-11-05"`

  - `"resumption-2026-10-08"`

  - `"thinking-display-titles-2026-12-01"`

  - `"user-profiles-billing-2026-10-01"`

#### Returns

- `BetaManagedAgentsBedrockMemoryVersion object`

  One entry in a memory's history on Amazon Bedrock, recording a single change and who made it.

  Every change to a memory adds one version, whether it came through the API or through a memory tool. Retrieving a redacted version succeeds, with `content`, `path`, `content_size_bytes`, and `content_sha256` set to `null`. Check `redacted_at` to find out whether a version was redacted.

  - `type: "memory_version"`

  - `id: string`

    Unique identifier for this version (a `memver_...` value).

    pattern: ^memver_(local_)?[0-9A-Za-z]{24}$

  - `content: string or null`

    The memory's UTF-8 text content as of this version. `null` when `view=basic`, when `operation` is `deleted`, or when redacted.

  - `content_sha256: string or null`

    Lowercase hex SHA-256 digest of `content` as of this version (64 characters). `null` when `operation` is `deleted` or when redacted.

  - `content_size_bytes: number or null`

    Size of `content` in bytes as of this version. `null` when `operation` is `deleted` or when redacted.

    format: int32

  - `created_at: string`

    When this version was written.

    format: date-time

  - `created_by: BetaManagedAgentsBedrockMemoryActor`

    Who made this change to the memory. Redacting the version doesn't change this field.

    - `BetaManagedAgentsBedrockSessionActor object`

      A write that an agent made through a memory tool.

      - `type: "session_actor"`

      - `session_id: string`

        ID of the session (`sesn_...`).

      - `session_thread_id: string`

        ID of the thread whose agent made the call (`sthr_...`).

        pattern: ^sthr_(local_)?01[1-9A-HJ-NP-Za-km-z]{22}$

      - `tool_use_id: string`

        The `id` of the call's `agent.tool_use` event (`sevt_...`).

        pattern: ^sevt_(local_)?01[1-9A-HJ-NP-Za-km-z]{22}$

    - `BetaManagedAgentsPersonActor object`

      A person who signed in through an identity provider.

      - `type: "person_actor"`

      - `issuer: string`

        The person's identity provider.

        maxLength: 512

      - `subject: string`

        The person's subject at that identity provider.

        maxLength: 1024

    - `BetaManagedAgentsRoleActor object`

      An IAM role.

      - `type: "role_actor"`

      - `arn: string`

        The IAM role's ARN.

        maxLength: 768

      - `role_id: string`

        The IAM role's unique ID.

        maxLength: 128

    - `BetaManagedAgentsIAMUserActor object`

      An IAM user.

      - `type: "iam_user_actor"`

      - `arn: string`

        The IAM user's ARN at the time of the request. Renaming the user changes its ARN and not its ID.

        maxLength: 768

      - `iam_user_id: string`

        The IAM user's unique ID.

        maxLength: 128

    - `BetaManagedAgentsRootUserActor object`

      The root user of an AWS account.

      - `type: "root_user_actor"`

      - `arn: string`

        The root user's ARN.

        maxLength: 768

  - `memory_id: string`

    The ID of the memory that this version belongs to (`mem_...`). It stays valid as a filter after the memory is deleted.

    pattern: ^mem_(local_)?[0-9A-Za-z]{24}$

  - `memory_store_id: string`

    ID of the memory store this version belongs to (a `memstore_...` value).

    pattern: ^memstore_(local_)?[0-9A-Za-z]{24}$

  - `operation: BetaManagedAgentsMemoryVersionOperation`

    The kind of change this version records: `created`, `modified`, or `deleted`.

    - `"created"`

      The memory was created. The first version in any memory's lineage.

    - `"modified"`

      The memory's `content`, `path`, or both were changed via update. Writes the agent makes through the filesystem mount also appear as `modified`.

    - `"deleted"`

      The memory was deleted. The `content`, `content_size_bytes`, and `content_sha256` fields are `null` on this version. The preceding version, while it is retained, records the deleted content's size and hash.

  - `path: string or null`

    The memory's path at the time of this write. `null` when redacted.

  - `redacted_at: string or null`

    When the version was redacted, or `null` if it hasn't been.

    format: date-time

  - `redacted_by: BetaManagedAgentsCallerIdentity or null`

    The caller that redacted this version, or `null` if it has not been redacted. Never a session: no memory tool redacts.

    - `BetaManagedAgentsPersonActor object`

      A person who signed in through an identity provider.

    - `BetaManagedAgentsRoleActor object`

      An IAM role.

    - `BetaManagedAgentsIAMUserActor object`

      An IAM user.

    - `BetaManagedAgentsRootUserActor object`

      The root user of an AWS account.

#### Example

```bash
curl https://bedrock.$AWS_REGION.amazonaws.com/anthropic/v1/memory_stores/$MEMORY_STORE_ID/memory_versions/$MEMORY_VERSION_ID/redact \
    -X POST \
    -H 'anthropic-version: 2026-10-21' \
    -H 'anthropic-beta: managed-agents-2026-04-01' \
    --aws-sigv4 "aws:amz:$AWS_REGION:bedrock" \
    --user "$AWS_ACCESS_KEY_ID:$AWS_SECRET_ACCESS_KEY" \
    -H "x-amz-security-token: $AWS_SESSION_TOKEN"
```

##### Response (200)

```json
{
  "id": "memver_011CZkZBJq5dWxk9fVLNcPht",
  "content": null,
  "content_sha256": "ba7936d94c84d948a2232088f78228f175df6a8353b2d5bc9228eee5794a0024",
  "content_size_bytes": 28,
  "created_at": "2026-03-15T10:00:00Z",
  "created_by": {
    "session_id": "sesn_011CZkZAtmR3yMPDzynEDxu7",
    "session_thread_id": "sthr_011CZkZVWa6oJjw1rgXZpnBt",
    "tool_use_id": "sevt_011CZkZHLu7fYzm1hXNPeRjv",
    "type": "session_actor"
  },
  "memory_id": "mem_011CZkZ9X2dpNyB6YbtxvB6e",
  "memory_store_id": "memstore_01Wf3kQ8tZxB2mVr7HcJ4aNd",
  "operation": "created",
  "path": "/preferences/formatting.md",
  "redacted_at": null,
  "redacted_by": null,
  "type": "memory_version"
}
```