---
title: Bundles
url: https://platform.claude.com/docs/en/api/beta/organization/claude_tag/bundles
---

# Bundles

## List Bundles

**GET** `/v1/organizations/claude_tag/bundles`

List the organization's Bundles, newest first by `created_at`. A Bundle that Claude Tag manages for itself is not listed.

### Query parameters

- `limit: optional number`

  Number of items to return per page, between 1 and 100. Defaults to 20.

  format: int32, maximum: 100

- `page: optional string`

  Opaque cursor from a previous response's `next_page`.

### Headers

- `"anthropic-version": optional string`

  The version of the Claude API you want to use.

  Read more about versioning and our version history [here](https://platform.claude.com/docs/en/api/versioning?sdk=http).

- `"anthropic-beta": optional array of AnthropicBeta`

  This endpoint is in beta: requests must send `experimental-claude-tag-2026-10-21` in this header.

  - `string`

  - `"computer-use-2024-10-22"`

  - `"computer-use-2025-01-24"`

  - `"output-128k-2025-02-19"`

  - `"mcp-client-2025-04-04"`

  - `"mcp-client-2025-11-20"`

  - `"dev-full-thinking-2025-05-14"`

  - `"interleaved-thinking-2025-05-14"`

  - `"code-execution-2025-05-22"`

  - `"context-1m-2025-08-07"`

  - `"context-management-2025-06-27"`

  - `"model-context-window-exceeded-2025-08-26"`

  - `"fast-mode-2026-02-01"`

  - `"output-300k-2026-03-24"`

  - `"user-profiles-2026-03-24"`

  - `"user-profiles-2026-08-18"`

  - `"user-profiles-2026-09-04"`

  - `"advisor-tool-2026-03-01"`

  - `"managed-agents-2026-04-01"`

  - `"dreaming-2026-04-21"`

  - `"thinking-token-count-2026-05-13"`

  - `"server-side-fallback-2026-06-01"`

  - `"server-side-fallback-2026-07-01"`

  - `"fallback-credit-2026-06-01"`

  - `"fallback-credit-2026-07-01"`

  - `"agent-memory-2026-07-22"`

  - `"mid-conversation-tool-changes-2026-07-01"`

  - `"compact-2026-01-12"`

  - `"computer-use-2025-11-24"`

  - `"mcp-tunnels-2026-06-22"`

  - `"structured-outputs-2025-11-13"`

  - `"task-budgets-2026-03-13"`

  - `"thinking-display-updates-2026-08-18"`

  - `"mid-conversation-output-config-2026-07-01"`

  - `"thinking-binding-controls-2026-08-01"`

  - `"mid-conversation-system-clear-at-2026-08-21"`

  - `"compact-2026-09-04"`

  - `"inline-tools-2026-09-15"`

  - `"mcp-client-2026-09-15"`

  - `"ce-plugins-2026-09-01"`

  - `"spend-limit-reads-2026-09-26"`

  - `"telemetry-destinations-2026-08-11"`

  - `"webhooks-2026-10-07"`

  - `"admin-user-sign-out-2026-10-08"`

  - `"message-threads-2026-08-12"`

  - `"analytics-usage-cost-2026-08-24"`

  - `"experimental-claude-tag-2026-10-21"`

  - `"admin-ip-allowlist-2026-10-22"`

  - `"ce-claude-code-managed-settings-2026-10-06"`

  - `"ce-connectors-2026-09-16"`

  - `"ce-project-tags-2026-10-09"`

  - `"efs-2026-10-01"`

  - `"google-managed-data-controls-2026-09-01"`

  - `"mcp-client-2026-11-21"`

  - `"platform-efs-attestation-2026-11-05"`

  - `"resumption-2026-10-08"`

  - `"thinking-display-titles-2026-12-01"`

  - `"user-profiles-billing-2026-10-01"`

### Returns

- `data: array of BetaClaudeTagBundle`

  Bundles on this page, newest first.

  - `type: "bundle"`

  - `id: string`

    The Bundle's identifier. Starts with `capp_`.

  - `created_at: string`

    Time the Bundle was created.

    format: date-time

  - `description: string or null`

    What the Bundle is for. Null when it has none.

  - `display_name: string`

    The Bundle's name. Always set.

  - `instructions: string or null`

    Instructions for Claude, added to the instructions of every session that can use the Bundle. Null when it has none.

  - `updated_at: string`

    Time of the last change to the Bundle.

    format: date-time

- `next_page: string or null`

  Cursor for the next page. Null on the last page.

### Errors

Any method can also return the general [HTTP errors](https://platform.claude.com/docs/en/api/errors?sdk=http).

Each code below is the value of `error.details.error_code` in the response body.

- `api_key_scope_missing` (HTTP status 403)

  The API key lacks the scope the request needs: `read:claude_tag` for a read, `write:claude_tag` for a change.

- `claude_tag_writes_not_enabled` (HTTP status 403)

  Changes through the Claude Tag API are not enabled for the organization.

- `compliance_configuration_restricted` (HTTP status 403)

  The organization's compliance configuration does not let Claude Tag store anything new.

- `organization_level_scoped_api_key_required` (HTTP status 403)

  The credential is not a scoped API key that is bound at the organization level.

### Example

```bash
curl https://api.anthropic.com/v1/organizations/claude_tag/bundles \
    -H 'anthropic-version: 2026-10-21' \
    -H 'anthropic-beta: experimental-claude-tag-2026-10-21' \
    -H "Authorization: Bearer $ANTHROPIC_API_KEY"
```

#### Response (200)

```json
{
  "data": [
    {
      "id": "id",
      "created_at": "2019-12-27T18:11:19.117Z",
      "description": "description",
      "display_name": "display_name",
      "instructions": "instructions",
      "type": "bundle",
      "updated_at": "2019-12-27T18:11:19.117Z"
    }
  ],
  "next_page": "next_page"
}
```

## Create Bundle

**POST** `/v1/organizations/claude_tag/bundles`

Create a Bundle. The new Bundle grants nothing and is not attached to anything. Two Bundles can have the same `display_name`, so sending the request again creates a second Bundle. After a timeout or a 5xx error, wait briefly, then list the Bundles before you send the request again. The request returns 400 if the organization already has 400 or more Bundles.

### Headers

- `"anthropic-version": optional string`

  The version of the Claude API you want to use.

  Read more about versioning and our version history [here](https://platform.claude.com/docs/en/api/versioning?sdk=http).

- `"anthropic-beta": optional array of AnthropicBeta`

  This endpoint is in beta: requests must send `experimental-claude-tag-2026-10-21` in this header.

  - `string`

  - `"computer-use-2024-10-22"`

  - `"computer-use-2025-01-24"`

  - `"output-128k-2025-02-19"`

  - `"mcp-client-2025-04-04"`

  - `"mcp-client-2025-11-20"`

  - `"dev-full-thinking-2025-05-14"`

  - `"interleaved-thinking-2025-05-14"`

  - `"code-execution-2025-05-22"`

  - `"context-1m-2025-08-07"`

  - `"context-management-2025-06-27"`

  - `"model-context-window-exceeded-2025-08-26"`

  - `"fast-mode-2026-02-01"`

  - `"output-300k-2026-03-24"`

  - `"user-profiles-2026-03-24"`

  - `"user-profiles-2026-08-18"`

  - `"user-profiles-2026-09-04"`

  - `"advisor-tool-2026-03-01"`

  - `"managed-agents-2026-04-01"`

  - `"dreaming-2026-04-21"`

  - `"thinking-token-count-2026-05-13"`

  - `"server-side-fallback-2026-06-01"`

  - `"server-side-fallback-2026-07-01"`

  - `"fallback-credit-2026-06-01"`

  - `"fallback-credit-2026-07-01"`

  - `"agent-memory-2026-07-22"`

  - `"mid-conversation-tool-changes-2026-07-01"`

  - `"compact-2026-01-12"`

  - `"computer-use-2025-11-24"`

  - `"mcp-tunnels-2026-06-22"`

  - `"structured-outputs-2025-11-13"`

  - `"task-budgets-2026-03-13"`

  - `"thinking-display-updates-2026-08-18"`

  - `"mid-conversation-output-config-2026-07-01"`

  - `"thinking-binding-controls-2026-08-01"`

  - `"mid-conversation-system-clear-at-2026-08-21"`

  - `"compact-2026-09-04"`

  - `"inline-tools-2026-09-15"`

  - `"mcp-client-2026-09-15"`

  - `"ce-plugins-2026-09-01"`

  - `"spend-limit-reads-2026-09-26"`

  - `"telemetry-destinations-2026-08-11"`

  - `"webhooks-2026-10-07"`

  - `"admin-user-sign-out-2026-10-08"`

  - `"message-threads-2026-08-12"`

  - `"analytics-usage-cost-2026-08-24"`

  - `"experimental-claude-tag-2026-10-21"`

  - `"admin-ip-allowlist-2026-10-22"`

  - `"ce-claude-code-managed-settings-2026-10-06"`

  - `"ce-connectors-2026-09-16"`

  - `"ce-project-tags-2026-10-09"`

  - `"efs-2026-10-01"`

  - `"google-managed-data-controls-2026-09-01"`

  - `"mcp-client-2026-11-21"`

  - `"platform-efs-attestation-2026-11-05"`

  - `"resumption-2026-10-08"`

  - `"thinking-display-titles-2026-12-01"`

  - `"user-profiles-billing-2026-10-01"`

### Body parameters

- `display_name: string`

  The Bundle's name: a single line of up to 200 bytes (UTF-8) that is not blank. Another Bundle can have the same name.

- `description: optional string or null`

  What the Bundle is for, up to 2,000 bytes (UTF-8). Leading and trailing white space is removed. If null or blank, the Bundle has no description.

- `instructions: optional string or null`

  Instructions for Claude, up to 10,000 bytes (UTF-8), added to the instructions of every session that can use the Bundle. If null or empty, the Bundle has no instructions.

### Returns

- `BetaClaudeTagBundle object`

  A named set of access that Claude can use in a Slack channel or a Slack workspace: connectors, Plugins, repositories, credentials, and domains. You can create and edit a Bundle in claude.ai or through this API. You can change its connectors or delete the Bundle only in claude.ai.

  - `type: "bundle"`

  - `id: string`

    The Bundle's identifier. Starts with `capp_`.

  - `created_at: string`

    Time the Bundle was created.

    format: date-time

  - `description: string or null`

    What the Bundle is for. Null when it has none.

  - `display_name: string`

    The Bundle's name. Always set.

  - `instructions: string or null`

    Instructions for Claude, added to the instructions of every session that can use the Bundle. Null when it has none.

  - `updated_at: string`

    Time of the last change to the Bundle.

    format: date-time

### Errors

Any method can also return the general [HTTP errors](https://platform.claude.com/docs/en/api/errors?sdk=http).

Each code below is the value of `error.details.error_code` in the response body.

- `bundle_limit_exceeded` (HTTP status 400)

  The organization has reached the limit on Bundles.

- `cmek_not_ruled_out` (HTTP status 400)

  The request is not supported for an organization that may use customer-managed encryption keys.

- `cmek_operation_unsupported` (HTTP status 400)

  The request is not supported for an organization that uses customer-managed encryption keys.

- `api_key_scope_missing` (HTTP status 403)

  The API key lacks the scope the request needs: `read:claude_tag` for a read, `write:claude_tag` for a change.

- `claude_tag_writes_not_enabled` (HTTP status 403)

  Changes through the Claude Tag API are not enabled for the organization.

- `compliance_configuration_restricted` (HTTP status 403)

  The organization's compliance configuration does not let Claude Tag store anything new.

- `organization_level_scoped_api_key_required` (HTTP status 403)

  The credential is not a scoped API key that is bound at the organization level.

- `remote_sessions_not_enabled` (HTTP status 403)

  Remote sessions are not enabled for the organization.

### Example

```bash
curl https://api.anthropic.com/v1/organizations/claude_tag/bundles \
    -H 'Content-Type: application/json' \
    -H 'anthropic-version: 2026-10-21' \
    -H 'anthropic-beta: experimental-claude-tag-2026-10-21' \
    -H "Authorization: Bearer $ANTHROPIC_API_KEY" \
    -d '{
          "display_name": "display_name"
        }'
```

#### Response (200)

```json
{
  "id": "id",
  "created_at": "2019-12-27T18:11:19.117Z",
  "description": "description",
  "display_name": "display_name",
  "instructions": "instructions",
  "type": "bundle",
  "updated_at": "2019-12-27T18:11:19.117Z"
}
```

## Get Bundle

**GET** `/v1/organizations/claude_tag/bundles/{bundle_id}`

Get one Bundle. What the Bundle grants is not returned. Get Bundle Plugins, Get Bundle Repositories, List Bundle Credentials, and List Bundle Domains return its Plugins, repositories, credentials (without any secret), and domains.

### Path parameters

- `bundle_id: string`

  The Bundle's identifier, starting with `capp_`.

### Headers

- `"anthropic-version": optional string`

  The version of the Claude API you want to use.

  Read more about versioning and our version history [here](https://platform.claude.com/docs/en/api/versioning?sdk=http).

- `"anthropic-beta": optional array of AnthropicBeta`

  This endpoint is in beta: requests must send `experimental-claude-tag-2026-10-21` in this header.

  - `string`

  - `"computer-use-2024-10-22"`

  - `"computer-use-2025-01-24"`

  - `"output-128k-2025-02-19"`

  - `"mcp-client-2025-04-04"`

  - `"mcp-client-2025-11-20"`

  - `"dev-full-thinking-2025-05-14"`

  - `"interleaved-thinking-2025-05-14"`

  - `"code-execution-2025-05-22"`

  - `"context-1m-2025-08-07"`

  - `"context-management-2025-06-27"`

  - `"model-context-window-exceeded-2025-08-26"`

  - `"fast-mode-2026-02-01"`

  - `"output-300k-2026-03-24"`

  - `"user-profiles-2026-03-24"`

  - `"user-profiles-2026-08-18"`

  - `"user-profiles-2026-09-04"`

  - `"advisor-tool-2026-03-01"`

  - `"managed-agents-2026-04-01"`

  - `"dreaming-2026-04-21"`

  - `"thinking-token-count-2026-05-13"`

  - `"server-side-fallback-2026-06-01"`

  - `"server-side-fallback-2026-07-01"`

  - `"fallback-credit-2026-06-01"`

  - `"fallback-credit-2026-07-01"`

  - `"agent-memory-2026-07-22"`

  - `"mid-conversation-tool-changes-2026-07-01"`

  - `"compact-2026-01-12"`

  - `"computer-use-2025-11-24"`

  - `"mcp-tunnels-2026-06-22"`

  - `"structured-outputs-2025-11-13"`

  - `"task-budgets-2026-03-13"`

  - `"thinking-display-updates-2026-08-18"`

  - `"mid-conversation-output-config-2026-07-01"`

  - `"thinking-binding-controls-2026-08-01"`

  - `"mid-conversation-system-clear-at-2026-08-21"`

  - `"compact-2026-09-04"`

  - `"inline-tools-2026-09-15"`

  - `"mcp-client-2026-09-15"`

  - `"ce-plugins-2026-09-01"`

  - `"spend-limit-reads-2026-09-26"`

  - `"telemetry-destinations-2026-08-11"`

  - `"webhooks-2026-10-07"`

  - `"admin-user-sign-out-2026-10-08"`

  - `"message-threads-2026-08-12"`

  - `"analytics-usage-cost-2026-08-24"`

  - `"experimental-claude-tag-2026-10-21"`

  - `"admin-ip-allowlist-2026-10-22"`

  - `"ce-claude-code-managed-settings-2026-10-06"`

  - `"ce-connectors-2026-09-16"`

  - `"ce-project-tags-2026-10-09"`

  - `"efs-2026-10-01"`

  - `"google-managed-data-controls-2026-09-01"`

  - `"mcp-client-2026-11-21"`

  - `"platform-efs-attestation-2026-11-05"`

  - `"resumption-2026-10-08"`

  - `"thinking-display-titles-2026-12-01"`

  - `"user-profiles-billing-2026-10-01"`

### Returns

- `BetaClaudeTagBundle object`

  A named set of access that Claude can use in a Slack channel or a Slack workspace: connectors, Plugins, repositories, credentials, and domains. You can create and edit a Bundle in claude.ai or through this API. You can change its connectors or delete the Bundle only in claude.ai.

  - `type: "bundle"`

  - `id: string`

    The Bundle's identifier. Starts with `capp_`.

  - `created_at: string`

    Time the Bundle was created.

    format: date-time

  - `description: string or null`

    What the Bundle is for. Null when it has none.

  - `display_name: string`

    The Bundle's name. Always set.

  - `instructions: string or null`

    Instructions for Claude, added to the instructions of every session that can use the Bundle. Null when it has none.

  - `updated_at: string`

    Time of the last change to the Bundle.

    format: date-time

### Errors

Any method can also return the general [HTTP errors](https://platform.claude.com/docs/en/api/errors?sdk=http).

Each code below is the value of `error.details.error_code` in the response body.

- `api_key_scope_missing` (HTTP status 403)

  The API key lacks the scope the request needs: `read:claude_tag` for a read, `write:claude_tag` for a change.

- `claude_tag_writes_not_enabled` (HTTP status 403)

  Changes through the Claude Tag API are not enabled for the organization.

- `compliance_configuration_restricted` (HTTP status 403)

  The organization's compliance configuration does not let Claude Tag store anything new.

- `organization_level_scoped_api_key_required` (HTTP status 403)

  The credential is not a scoped API key that is bound at the organization level.

### Example

```bash
curl https://api.anthropic.com/v1/organizations/claude_tag/bundles/$BUNDLE_ID \
    -H 'anthropic-version: 2026-10-21' \
    -H 'anthropic-beta: experimental-claude-tag-2026-10-21' \
    -H "Authorization: Bearer $ANTHROPIC_API_KEY"
```

#### Response (200)

```json
{
  "id": "id",
  "created_at": "2019-12-27T18:11:19.117Z",
  "description": "description",
  "display_name": "display_name",
  "instructions": "instructions",
  "type": "bundle",
  "updated_at": "2019-12-27T18:11:19.117Z"
}
```

## Update Bundle

**POST** `/v1/organizations/claude_tag/bundles/{bundle_id}`

Change a Bundle's name, description, or instructions. The update is partial: a field left out is unchanged. To clear `description` or `instructions`, send null or an empty string. The later of two updates wins. Sessions that start after the change use the new instructions; sessions already running keep the ones they started with. Some Bundles are managed in claude.ai, and an update of one returns 400.

### Path parameters

- `bundle_id: string`

  The Bundle's identifier, starting with `capp_`.

### Headers

- `"anthropic-version": optional string`

  The version of the Claude API you want to use.

  Read more about versioning and our version history [here](https://platform.claude.com/docs/en/api/versioning?sdk=http).

- `"anthropic-beta": optional array of AnthropicBeta`

  This endpoint is in beta: requests must send `experimental-claude-tag-2026-10-21` in this header.

  - `string`

  - `"computer-use-2024-10-22"`

  - `"computer-use-2025-01-24"`

  - `"output-128k-2025-02-19"`

  - `"mcp-client-2025-04-04"`

  - `"mcp-client-2025-11-20"`

  - `"dev-full-thinking-2025-05-14"`

  - `"interleaved-thinking-2025-05-14"`

  - `"code-execution-2025-05-22"`

  - `"context-1m-2025-08-07"`

  - `"context-management-2025-06-27"`

  - `"model-context-window-exceeded-2025-08-26"`

  - `"fast-mode-2026-02-01"`

  - `"output-300k-2026-03-24"`

  - `"user-profiles-2026-03-24"`

  - `"user-profiles-2026-08-18"`

  - `"user-profiles-2026-09-04"`

  - `"advisor-tool-2026-03-01"`

  - `"managed-agents-2026-04-01"`

  - `"dreaming-2026-04-21"`

  - `"thinking-token-count-2026-05-13"`

  - `"server-side-fallback-2026-06-01"`

  - `"server-side-fallback-2026-07-01"`

  - `"fallback-credit-2026-06-01"`

  - `"fallback-credit-2026-07-01"`

  - `"agent-memory-2026-07-22"`

  - `"mid-conversation-tool-changes-2026-07-01"`

  - `"compact-2026-01-12"`

  - `"computer-use-2025-11-24"`

  - `"mcp-tunnels-2026-06-22"`

  - `"structured-outputs-2025-11-13"`

  - `"task-budgets-2026-03-13"`

  - `"thinking-display-updates-2026-08-18"`

  - `"mid-conversation-output-config-2026-07-01"`

  - `"thinking-binding-controls-2026-08-01"`

  - `"mid-conversation-system-clear-at-2026-08-21"`

  - `"compact-2026-09-04"`

  - `"inline-tools-2026-09-15"`

  - `"mcp-client-2026-09-15"`

  - `"ce-plugins-2026-09-01"`

  - `"spend-limit-reads-2026-09-26"`

  - `"telemetry-destinations-2026-08-11"`

  - `"webhooks-2026-10-07"`

  - `"admin-user-sign-out-2026-10-08"`

  - `"message-threads-2026-08-12"`

  - `"analytics-usage-cost-2026-08-24"`

  - `"experimental-claude-tag-2026-10-21"`

  - `"admin-ip-allowlist-2026-10-22"`

  - `"ce-claude-code-managed-settings-2026-10-06"`

  - `"ce-connectors-2026-09-16"`

  - `"ce-project-tags-2026-10-09"`

  - `"efs-2026-10-01"`

  - `"google-managed-data-controls-2026-09-01"`

  - `"mcp-client-2026-11-21"`

  - `"platform-efs-attestation-2026-11-05"`

  - `"resumption-2026-10-08"`

  - `"thinking-display-titles-2026-12-01"`

  - `"user-profiles-billing-2026-10-01"`

### Body parameters

- `description: optional string or null`

  What the Bundle is for, up to 2,000 bytes (UTF-8). Leading and trailing white space is removed. Null or blank clears it.

- `display_name: optional string`

  The Bundle's name: a single line of up to 200 bytes (UTF-8) that is not blank. Another Bundle can have the same name.

- `instructions: optional string or null`

  Instructions for Claude, up to 10,000 bytes (UTF-8), added to the instructions of every session that can use the Bundle. Null or an empty string clears them.

### Returns

- `BetaClaudeTagBundle object`

  A named set of access that Claude can use in a Slack channel or a Slack workspace: connectors, Plugins, repositories, credentials, and domains. You can create and edit a Bundle in claude.ai or through this API. You can change its connectors or delete the Bundle only in claude.ai.

  - `type: "bundle"`

  - `id: string`

    The Bundle's identifier. Starts with `capp_`.

  - `created_at: string`

    Time the Bundle was created.

    format: date-time

  - `description: string or null`

    What the Bundle is for. Null when it has none.

  - `display_name: string`

    The Bundle's name. Always set.

  - `instructions: string or null`

    Instructions for Claude, added to the instructions of every session that can use the Bundle. Null when it has none.

  - `updated_at: string`

    Time of the last change to the Bundle.

    format: date-time

### Errors

Any method can also return the general [HTTP errors](https://platform.claude.com/docs/en/api/errors?sdk=http).

Each code below is the value of `error.details.error_code` in the response body.

- `bundle_attachment_not_supported` (HTTP status 400)

  The Bundle has an attachment this API does not support editing, so the Bundle can be changed only in claude.ai.

- `bundle_on_call` (HTTP status 400)

  This Bundle is managed in claude.ai and can't be changed through the API.

- `cmek_not_ruled_out` (HTTP status 400)

  The request is not supported for an organization that may use customer-managed encryption keys.

- `cmek_operation_unsupported` (HTTP status 400)

  The request is not supported for an organization that uses customer-managed encryption keys.

- `api_key_scope_missing` (HTTP status 403)

  The API key lacks the scope the request needs: `read:claude_tag` for a read, `write:claude_tag` for a change.

- `claude_tag_writes_not_enabled` (HTTP status 403)

  Changes through the Claude Tag API are not enabled for the organization.

- `compliance_configuration_restricted` (HTTP status 403)

  The organization's compliance configuration does not let Claude Tag store anything new.

- `organization_level_scoped_api_key_required` (HTTP status 403)

  The credential is not a scoped API key that is bound at the organization level.

- `remote_sessions_not_enabled` (HTTP status 403)

  Remote sessions are not enabled for the organization.

- `slack_channel_set_up_settings_conflict` (HTTP status 409)

  The request set the channel up, and something else then changed the channel or removed it. Nothing of `settings` was stored.

### Example

```bash
curl https://api.anthropic.com/v1/organizations/claude_tag/bundles/$BUNDLE_ID \
    -H 'Content-Type: application/json' \
    -H 'anthropic-version: 2026-10-21' \
    -H 'anthropic-beta: experimental-claude-tag-2026-10-21' \
    -H "Authorization: Bearer $ANTHROPIC_API_KEY" \
    -d '{}'
```

#### Response (200)

```json
{
  "id": "id",
  "created_at": "2019-12-27T18:11:19.117Z",
  "description": "description",
  "display_name": "display_name",
  "instructions": "instructions",
  "type": "bundle",
  "updated_at": "2019-12-27T18:11:19.117Z"
}
```

## Domain types

### Beta Claude Tag Bundle

- `BetaClaudeTagBundle object`

  A named set of access that Claude can use in a Slack channel or a Slack workspace: connectors, Plugins, repositories, credentials, and domains. You can create and edit a Bundle in claude.ai or through this API. You can change its connectors or delete the Bundle only in claude.ai.

  - `type: "bundle"`

  - `id: string`

    The Bundle's identifier. Starts with `capp_`.

  - `created_at: string`

    Time the Bundle was created.

    format: date-time

  - `description: string or null`

    What the Bundle is for. Null when it has none.

  - `display_name: string`

    The Bundle's name. Always set.

  - `instructions: string or null`

    Instructions for Claude, added to the instructions of every session that can use the Bundle. Null when it has none.

  - `updated_at: string`

    Time of the last change to the Bundle.

    format: date-time

## Bundles › Plugins

### Get Bundle Plugins

**GET** `/v1/organizations/claude_tag/bundles/{bundle_id}/plugins`

Get the identifiers of the Plugins a Bundle holds.

#### Path parameters

- `bundle_id: string`

  The Bundle's identifier, starting with `capp_`.

#### Headers

- `"anthropic-version": optional string`

  The version of the Claude API you want to use.

  Read more about versioning and our version history [here](https://platform.claude.com/docs/en/api/versioning?sdk=http).

- `"anthropic-beta": optional array of AnthropicBeta`

  This endpoint is in beta: requests must send `experimental-claude-tag-2026-10-21` in this header.

  - `string`

  - `"computer-use-2024-10-22"`

  - `"computer-use-2025-01-24"`

  - `"output-128k-2025-02-19"`

  - `"mcp-client-2025-04-04"`

  - `"mcp-client-2025-11-20"`

  - `"dev-full-thinking-2025-05-14"`

  - `"interleaved-thinking-2025-05-14"`

  - `"code-execution-2025-05-22"`

  - `"context-1m-2025-08-07"`

  - `"context-management-2025-06-27"`

  - `"model-context-window-exceeded-2025-08-26"`

  - `"fast-mode-2026-02-01"`

  - `"output-300k-2026-03-24"`

  - `"user-profiles-2026-03-24"`

  - `"user-profiles-2026-08-18"`

  - `"user-profiles-2026-09-04"`

  - `"advisor-tool-2026-03-01"`

  - `"managed-agents-2026-04-01"`

  - `"dreaming-2026-04-21"`

  - `"thinking-token-count-2026-05-13"`

  - `"server-side-fallback-2026-06-01"`

  - `"server-side-fallback-2026-07-01"`

  - `"fallback-credit-2026-06-01"`

  - `"fallback-credit-2026-07-01"`

  - `"agent-memory-2026-07-22"`

  - `"mid-conversation-tool-changes-2026-07-01"`

  - `"compact-2026-01-12"`

  - `"computer-use-2025-11-24"`

  - `"mcp-tunnels-2026-06-22"`

  - `"structured-outputs-2025-11-13"`

  - `"task-budgets-2026-03-13"`

  - `"thinking-display-updates-2026-08-18"`

  - `"mid-conversation-output-config-2026-07-01"`

  - `"thinking-binding-controls-2026-08-01"`

  - `"mid-conversation-system-clear-at-2026-08-21"`

  - `"compact-2026-09-04"`

  - `"inline-tools-2026-09-15"`

  - `"mcp-client-2026-09-15"`

  - `"ce-plugins-2026-09-01"`

  - `"spend-limit-reads-2026-09-26"`

  - `"telemetry-destinations-2026-08-11"`

  - `"webhooks-2026-10-07"`

  - `"admin-user-sign-out-2026-10-08"`

  - `"message-threads-2026-08-12"`

  - `"analytics-usage-cost-2026-08-24"`

  - `"experimental-claude-tag-2026-10-21"`

  - `"admin-ip-allowlist-2026-10-22"`

  - `"ce-claude-code-managed-settings-2026-10-06"`

  - `"ce-connectors-2026-09-16"`

  - `"ce-project-tags-2026-10-09"`

  - `"efs-2026-10-01"`

  - `"google-managed-data-controls-2026-09-01"`

  - `"mcp-client-2026-11-21"`

  - `"platform-efs-attestation-2026-11-05"`

  - `"resumption-2026-10-08"`

  - `"thinking-display-titles-2026-12-01"`

  - `"user-profiles-billing-2026-10-01"`

#### Returns

- `BetaClaudeTagBundlePlugins object`

  The Plugins a Bundle holds, which load in the sessions that can use the Bundle.

  - `type: "bundle_plugins"`

  - `bundle_id: string`

    The Bundle's identifier. Starts with `capp_`.

  - `plugin_ids: array of string`

    The Plugins' identifiers, in the order the Bundle holds them. Each starts with `plugin_`, except that an entry added in claude.ai can have another form. Empty when it holds none.

#### Errors

Any method can also return the general [HTTP errors](https://platform.claude.com/docs/en/api/errors?sdk=http).

Each code below is the value of `error.details.error_code` in the response body.

- `api_key_scope_missing` (HTTP status 403)

  The API key lacks the scope the request needs: `read:claude_tag` for a read, `write:claude_tag` for a change.

- `claude_tag_writes_not_enabled` (HTTP status 403)

  Changes through the Claude Tag API are not enabled for the organization.

- `compliance_configuration_restricted` (HTTP status 403)

  The organization's compliance configuration does not let Claude Tag store anything new.

- `organization_level_scoped_api_key_required` (HTTP status 403)

  The credential is not a scoped API key that is bound at the organization level.

#### Example

```bash
curl https://api.anthropic.com/v1/organizations/claude_tag/bundles/$BUNDLE_ID/plugins \
    -H 'anthropic-version: 2026-10-21' \
    -H 'anthropic-beta: experimental-claude-tag-2026-10-21' \
    -H "Authorization: Bearer $ANTHROPIC_API_KEY"
```

##### Response (200)

```json
{
  "bundle_id": "capp_011CZkZjLP1cWxj5EtMmdgbq",
  "plugin_ids": [
    "plugin_01JyHfbRkZvD1gW7oTqXc3Ne"
  ],
  "type": "bundle_plugins"
}
```

### Update Bundle Plugins

**POST** `/v1/organizations/claude_tag/bundles/{bundle_id}/plugins`

Replace the Plugins a Bundle holds. `plugin_ids` replaces the whole list, null or an empty list clears it, and leaving it out changes nothing. Each Plugin the update adds must be available to the organization; one the Bundle already holds can always be kept. The later of two updates wins. Some Bundles are managed in claude.ai, and an update of one returns 400.

#### Path parameters

- `bundle_id: string`

  The Bundle's identifier, starting with `capp_`.

#### Headers

- `"anthropic-version": optional string`

  The version of the Claude API you want to use.

  Read more about versioning and our version history [here](https://platform.claude.com/docs/en/api/versioning?sdk=http).

- `"anthropic-beta": optional array of AnthropicBeta`

  This endpoint is in beta: requests must send `experimental-claude-tag-2026-10-21` in this header.

  - `string`

  - `"computer-use-2024-10-22"`

  - `"computer-use-2025-01-24"`

  - `"output-128k-2025-02-19"`

  - `"mcp-client-2025-04-04"`

  - `"mcp-client-2025-11-20"`

  - `"dev-full-thinking-2025-05-14"`

  - `"interleaved-thinking-2025-05-14"`

  - `"code-execution-2025-05-22"`

  - `"context-1m-2025-08-07"`

  - `"context-management-2025-06-27"`

  - `"model-context-window-exceeded-2025-08-26"`

  - `"fast-mode-2026-02-01"`

  - `"output-300k-2026-03-24"`

  - `"user-profiles-2026-03-24"`

  - `"user-profiles-2026-08-18"`

  - `"user-profiles-2026-09-04"`

  - `"advisor-tool-2026-03-01"`

  - `"managed-agents-2026-04-01"`

  - `"dreaming-2026-04-21"`

  - `"thinking-token-count-2026-05-13"`

  - `"server-side-fallback-2026-06-01"`

  - `"server-side-fallback-2026-07-01"`

  - `"fallback-credit-2026-06-01"`

  - `"fallback-credit-2026-07-01"`

  - `"agent-memory-2026-07-22"`

  - `"mid-conversation-tool-changes-2026-07-01"`

  - `"compact-2026-01-12"`

  - `"computer-use-2025-11-24"`

  - `"mcp-tunnels-2026-06-22"`

  - `"structured-outputs-2025-11-13"`

  - `"task-budgets-2026-03-13"`

  - `"thinking-display-updates-2026-08-18"`

  - `"mid-conversation-output-config-2026-07-01"`

  - `"thinking-binding-controls-2026-08-01"`

  - `"mid-conversation-system-clear-at-2026-08-21"`

  - `"compact-2026-09-04"`

  - `"inline-tools-2026-09-15"`

  - `"mcp-client-2026-09-15"`

  - `"ce-plugins-2026-09-01"`

  - `"spend-limit-reads-2026-09-26"`

  - `"telemetry-destinations-2026-08-11"`

  - `"webhooks-2026-10-07"`

  - `"admin-user-sign-out-2026-10-08"`

  - `"message-threads-2026-08-12"`

  - `"analytics-usage-cost-2026-08-24"`

  - `"experimental-claude-tag-2026-10-21"`

  - `"admin-ip-allowlist-2026-10-22"`

  - `"ce-claude-code-managed-settings-2026-10-06"`

  - `"ce-connectors-2026-09-16"`

  - `"ce-project-tags-2026-10-09"`

  - `"efs-2026-10-01"`

  - `"google-managed-data-controls-2026-09-01"`

  - `"mcp-client-2026-11-21"`

  - `"platform-efs-attestation-2026-11-05"`

  - `"resumption-2026-10-08"`

  - `"thinking-display-titles-2026-12-01"`

  - `"user-profiles-billing-2026-10-01"`

#### Body parameters

- `plugin_ids: optional array of string or null`

  The Plugins the Bundle is to hold, which replace the whole list. Each one the update adds is an identifier starting with `plugin_`, and entries the Bundle already holds can be sent back as they are. At most 200 distinct entries when the update adds one. Null or an empty list clears it.

#### Returns

- `BetaClaudeTagBundlePlugins object`

  The Plugins a Bundle holds, which load in the sessions that can use the Bundle.

  - `type: "bundle_plugins"`

  - `bundle_id: string`

    The Bundle's identifier. Starts with `capp_`.

  - `plugin_ids: array of string`

    The Plugins' identifiers, in the order the Bundle holds them. Each starts with `plugin_`, except that an entry added in claude.ai can have another form. Empty when it holds none.

#### Errors

Any method can also return the general [HTTP errors](https://platform.claude.com/docs/en/api/errors?sdk=http).

Each code below is the value of `error.details.error_code` in the response body.

- `bundle_attachment_not_supported` (HTTP status 400)

  The Bundle has an attachment this API does not support editing, so the Bundle can be changed only in claude.ai.

- `bundle_on_call` (HTTP status 400)

  This Bundle is managed in claude.ai and can't be changed through the API.

- `cmek_not_ruled_out` (HTTP status 400)

  The request is not supported for an organization that may use customer-managed encryption keys.

- `cmek_operation_unsupported` (HTTP status 400)

  The request is not supported for an organization that uses customer-managed encryption keys.

- `plugin_limit_exceeded` (HTTP status 400)

  The update adds an entry, and the list would hold more distinct entries than the limit.

- `plugin_not_available` (HTTP status 400)

  The update adds a Plugin that is not available to the organization.

- `api_key_scope_missing` (HTTP status 403)

  The API key lacks the scope the request needs: `read:claude_tag` for a read, `write:claude_tag` for a change.

- `claude_tag_writes_not_enabled` (HTTP status 403)

  Changes through the Claude Tag API are not enabled for the organization.

- `compliance_configuration_restricted` (HTTP status 403)

  The organization's compliance configuration does not let Claude Tag store anything new.

- `organization_level_scoped_api_key_required` (HTTP status 403)

  The credential is not a scoped API key that is bound at the organization level.

- `remote_sessions_not_enabled` (HTTP status 403)

  Remote sessions are not enabled for the organization.

- `slack_channel_set_up_settings_conflict` (HTTP status 409)

  The request set the channel up, and something else then changed the channel or removed it. Nothing of `settings` was stored.

#### Example

```bash
curl https://api.anthropic.com/v1/organizations/claude_tag/bundles/$BUNDLE_ID/plugins \
    -H 'Content-Type: application/json' \
    -H 'anthropic-version: 2026-10-21' \
    -H 'anthropic-beta: experimental-claude-tag-2026-10-21' \
    -H "Authorization: Bearer $ANTHROPIC_API_KEY" \
    -d '{
          "plugin_ids": [
            "plugin_01JyHfbRkZvD1gW7oTqXc3Ne"
          ]
        }'
```

##### Response (200)

```json
{
  "bundle_id": "capp_011CZkZjLP1cWxj5EtMmdgbq",
  "plugin_ids": [
    "plugin_01JyHfbRkZvD1gW7oTqXc3Ne"
  ],
  "type": "bundle_plugins"
}
```

## Bundles › Repositories

### Get Bundle Repositories

**GET** `/v1/organizations/claude_tag/bundles/{bundle_id}/repositories`

Get the GitHub repositories a Bundle grants Claude write access or read-only access to, by their current names. Access to a personal account's repositories and access that Claude's GitHub App cannot use now are not returned.

#### Path parameters

- `bundle_id: string`

  The Bundle's identifier, starting with `capp_`.

#### Headers

- `"anthropic-version": optional string`

  The version of the Claude API you want to use.

  Read more about versioning and our version history [here](https://platform.claude.com/docs/en/api/versioning?sdk=http).

- `"anthropic-beta": optional array of AnthropicBeta`

  This endpoint is in beta: requests must send `experimental-claude-tag-2026-10-21` in this header.

  - `string`

  - `"computer-use-2024-10-22"`

  - `"computer-use-2025-01-24"`

  - `"output-128k-2025-02-19"`

  - `"mcp-client-2025-04-04"`

  - `"mcp-client-2025-11-20"`

  - `"dev-full-thinking-2025-05-14"`

  - `"interleaved-thinking-2025-05-14"`

  - `"code-execution-2025-05-22"`

  - `"context-1m-2025-08-07"`

  - `"context-management-2025-06-27"`

  - `"model-context-window-exceeded-2025-08-26"`

  - `"fast-mode-2026-02-01"`

  - `"output-300k-2026-03-24"`

  - `"user-profiles-2026-03-24"`

  - `"user-profiles-2026-08-18"`

  - `"user-profiles-2026-09-04"`

  - `"advisor-tool-2026-03-01"`

  - `"managed-agents-2026-04-01"`

  - `"dreaming-2026-04-21"`

  - `"thinking-token-count-2026-05-13"`

  - `"server-side-fallback-2026-06-01"`

  - `"server-side-fallback-2026-07-01"`

  - `"fallback-credit-2026-06-01"`

  - `"fallback-credit-2026-07-01"`

  - `"agent-memory-2026-07-22"`

  - `"mid-conversation-tool-changes-2026-07-01"`

  - `"compact-2026-01-12"`

  - `"computer-use-2025-11-24"`

  - `"mcp-tunnels-2026-06-22"`

  - `"structured-outputs-2025-11-13"`

  - `"task-budgets-2026-03-13"`

  - `"thinking-display-updates-2026-08-18"`

  - `"mid-conversation-output-config-2026-07-01"`

  - `"thinking-binding-controls-2026-08-01"`

  - `"mid-conversation-system-clear-at-2026-08-21"`

  - `"compact-2026-09-04"`

  - `"inline-tools-2026-09-15"`

  - `"mcp-client-2026-09-15"`

  - `"ce-plugins-2026-09-01"`

  - `"spend-limit-reads-2026-09-26"`

  - `"telemetry-destinations-2026-08-11"`

  - `"webhooks-2026-10-07"`

  - `"admin-user-sign-out-2026-10-08"`

  - `"message-threads-2026-08-12"`

  - `"analytics-usage-cost-2026-08-24"`

  - `"experimental-claude-tag-2026-10-21"`

  - `"admin-ip-allowlist-2026-10-22"`

  - `"ce-claude-code-managed-settings-2026-10-06"`

  - `"ce-connectors-2026-09-16"`

  - `"ce-project-tags-2026-10-09"`

  - `"efs-2026-10-01"`

  - `"google-managed-data-controls-2026-09-01"`

  - `"mcp-client-2026-11-21"`

  - `"platform-efs-attestation-2026-11-05"`

  - `"resumption-2026-10-08"`

  - `"thinking-display-titles-2026-12-01"`

  - `"user-profiles-billing-2026-10-01"`

#### Returns

- `BetaClaudeTagBundleRepositories object`

  The GitHub repositories a Bundle grants Claude write access or read-only access to.

  - `type: "bundle_repositories"`

  - `bundle_id: string`

    The Bundle's identifier, starting with `capp_`.

  - `read_only_repositories: array of string`

    The repositories with read-only access, spelled and sorted like `repositories`. A repository with write access is only in `repositories`.

  - `repositories: array of string`

    The repositories with write access. Entries of the form `owner/repo`, or `owner/*` for every repository Claude's GitHub App reaches in that GitHub organization, with `host/` in front on a GitHub Enterprise host. Each is spelled as GitHub spells it now, and the list is sorted by code point after lowercasing.

#### Errors

Any method can also return the general [HTTP errors](https://platform.claude.com/docs/en/api/errors?sdk=http).

Each code below is the value of `error.details.error_code` in the response body.

- `api_key_scope_missing` (HTTP status 403)

  The API key lacks the scope the request needs: `read:claude_tag` for a read, `write:claude_tag` for a change.

- `claude_tag_writes_not_enabled` (HTTP status 403)

  Changes through the Claude Tag API are not enabled for the organization.

- `compliance_configuration_restricted` (HTTP status 403)

  The organization's compliance configuration does not let Claude Tag store anything new.

- `organization_level_scoped_api_key_required` (HTTP status 403)

  The credential is not a scoped API key that is bound at the organization level.

#### Example

```bash
curl https://api.anthropic.com/v1/organizations/claude_tag/bundles/$BUNDLE_ID/repositories \
    -H 'anthropic-version: 2026-10-21' \
    -H 'anthropic-beta: experimental-claude-tag-2026-10-21' \
    -H "Authorization: Bearer $ANTHROPIC_API_KEY"
```

##### Response (200)

```json
{
  "bundle_id": "capp_011CZkZjLP1cWxj5EtMmdgbq",
  "read_only_repositories": [
    "acme/docs"
  ],
  "repositories": [
    "acme/api",
    "acme-labs/*"
  ],
  "type": "bundle_repositories"
}
```

### Update Bundle Repositories

**POST** `/v1/organizations/claude_tag/bundles/{bundle_id}/repositories`

Replace the GitHub repositories a Bundle grants Claude write access or read-only access to. A list left out is unchanged, and null or an empty list clears it. To move a repository from one list to the other, send both lists. An entry the list does not hold must be available to the organization. Access that a read does not return is left as it is, except that adding `owner/*` removes access to a repository that Claude's GitHub App no longer reaches in that GitHub organization. The later of two updates wins. Some Bundles are managed in claude.ai, and an update of one returns 400.

#### Path parameters

- `bundle_id: string`

  The Bundle's identifier, starting with `capp_`.

#### Headers

- `"anthropic-version": optional string`

  The version of the Claude API you want to use.

  Read more about versioning and our version history [here](https://platform.claude.com/docs/en/api/versioning?sdk=http).

- `"anthropic-beta": optional array of AnthropicBeta`

  This endpoint is in beta: requests must send `experimental-claude-tag-2026-10-21` in this header.

  - `string`

  - `"computer-use-2024-10-22"`

  - `"computer-use-2025-01-24"`

  - `"output-128k-2025-02-19"`

  - `"mcp-client-2025-04-04"`

  - `"mcp-client-2025-11-20"`

  - `"dev-full-thinking-2025-05-14"`

  - `"interleaved-thinking-2025-05-14"`

  - `"code-execution-2025-05-22"`

  - `"context-1m-2025-08-07"`

  - `"context-management-2025-06-27"`

  - `"model-context-window-exceeded-2025-08-26"`

  - `"fast-mode-2026-02-01"`

  - `"output-300k-2026-03-24"`

  - `"user-profiles-2026-03-24"`

  - `"user-profiles-2026-08-18"`

  - `"user-profiles-2026-09-04"`

  - `"advisor-tool-2026-03-01"`

  - `"managed-agents-2026-04-01"`

  - `"dreaming-2026-04-21"`

  - `"thinking-token-count-2026-05-13"`

  - `"server-side-fallback-2026-06-01"`

  - `"server-side-fallback-2026-07-01"`

  - `"fallback-credit-2026-06-01"`

  - `"fallback-credit-2026-07-01"`

  - `"agent-memory-2026-07-22"`

  - `"mid-conversation-tool-changes-2026-07-01"`

  - `"compact-2026-01-12"`

  - `"computer-use-2025-11-24"`

  - `"mcp-tunnels-2026-06-22"`

  - `"structured-outputs-2025-11-13"`

  - `"task-budgets-2026-03-13"`

  - `"thinking-display-updates-2026-08-18"`

  - `"mid-conversation-output-config-2026-07-01"`

  - `"thinking-binding-controls-2026-08-01"`

  - `"mid-conversation-system-clear-at-2026-08-21"`

  - `"compact-2026-09-04"`

  - `"inline-tools-2026-09-15"`

  - `"mcp-client-2026-09-15"`

  - `"ce-plugins-2026-09-01"`

  - `"spend-limit-reads-2026-09-26"`

  - `"telemetry-destinations-2026-08-11"`

  - `"webhooks-2026-10-07"`

  - `"admin-user-sign-out-2026-10-08"`

  - `"message-threads-2026-08-12"`

  - `"analytics-usage-cost-2026-08-24"`

  - `"experimental-claude-tag-2026-10-21"`

  - `"admin-ip-allowlist-2026-10-22"`

  - `"ce-claude-code-managed-settings-2026-10-06"`

  - `"ce-connectors-2026-09-16"`

  - `"ce-project-tags-2026-10-09"`

  - `"efs-2026-10-01"`

  - `"google-managed-data-controls-2026-09-01"`

  - `"mcp-client-2026-11-21"`

  - `"platform-efs-attestation-2026-11-05"`

  - `"resumption-2026-10-08"`

  - `"thinking-display-titles-2026-12-01"`

  - `"user-profiles-billing-2026-10-01"`

#### Body parameters

- `read_only_repositories: optional array of string or null`

  The whole list of repositories with read-only access. Each entry the update adds has the form `owner/repo`. Order and letter case are ignored. At most 1,000 distinct entries when the update adds one. Null or an empty list clears it.

- `repositories: optional array of string or null`

  The whole list, in the forms a read returns. Order and letter case are ignored. At most 1,000 distinct entries when the update adds one. Null or an empty list clears it.

#### Returns

- `BetaClaudeTagBundleRepositories object`

  The GitHub repositories a Bundle grants Claude write access or read-only access to.

  - `type: "bundle_repositories"`

  - `bundle_id: string`

    The Bundle's identifier, starting with `capp_`.

  - `read_only_repositories: array of string`

    The repositories with read-only access, spelled and sorted like `repositories`. A repository with write access is only in `repositories`.

  - `repositories: array of string`

    The repositories with write access. Entries of the form `owner/repo`, or `owner/*` for every repository Claude's GitHub App reaches in that GitHub organization, with `host/` in front on a GitHub Enterprise host. Each is spelled as GitHub spells it now, and the list is sorted by code point after lowercasing.

#### Errors

Any method can also return the general [HTTP errors](https://platform.claude.com/docs/en/api/errors?sdk=http).

Each code below is the value of `error.details.error_code` in the response body.

- `bundle_attachment_not_supported` (HTTP status 400)

  The Bundle has an attachment this API does not support editing, so the Bundle can be changed only in claude.ai.

- `bundle_on_call` (HTTP status 400)

  This Bundle is managed in claude.ai and can't be changed through the API.

- `cmek_not_ruled_out` (HTTP status 400)

  The request is not supported for an organization that may use customer-managed encryption keys.

- `cmek_operation_unsupported` (HTTP status 400)

  The request is not supported for an organization that uses customer-managed encryption keys.

- `repository_limit_exceeded` (HTTP status 400)

  The update adds an entry, and the request or the Bundle would hold more than the limit.

- `repository_not_available` (HTTP status 400)

  An added entry names nothing available to the organization.

- `repository_read_only` (HTTP status 400)

  An added entry of `repositories` would raise read-only access that the Bundle grants, and the request leaves `read_only_repositories` out.

- `repository_renamed` (HTTP status 400)

  An added entry is a former name of a repository that is available to the organization.

- `repository_writable` (HTTP status 400)

  An added entry of `read_only_repositories` names a repository that the Bundle grants write access to, and the request leaves `repositories` out.

- `api_key_scope_missing` (HTTP status 403)

  The API key lacks the scope the request needs: `read:claude_tag` for a read, `write:claude_tag` for a change.

- `claude_tag_writes_not_enabled` (HTTP status 403)

  Changes through the Claude Tag API are not enabled for the organization.

- `compliance_configuration_restricted` (HTTP status 403)

  The organization's compliance configuration does not let Claude Tag store anything new.

- `organization_level_scoped_api_key_required` (HTTP status 403)

  The credential is not a scoped API key that is bound at the organization level.

- `remote_sessions_not_enabled` (HTTP status 403)

  Remote sessions are not enabled for the organization.

- `slack_channel_set_up_settings_conflict` (HTTP status 409)

  The request set the channel up, and something else then changed the channel or removed it. Nothing of `settings` was stored.

#### Example

```bash
curl https://api.anthropic.com/v1/organizations/claude_tag/bundles/$BUNDLE_ID/repositories \
    -H 'Content-Type: application/json' \
    -H 'anthropic-version: 2026-10-21' \
    -H 'anthropic-beta: experimental-claude-tag-2026-10-21' \
    -H "Authorization: Bearer $ANTHROPIC_API_KEY" \
    -d '{
          "read_only_repositories": [
            "acme/docs"
          ],
          "repositories": [
            "acme/api",
            "acme-labs/*"
          ]
        }'
```

##### Response (200)

```json
{
  "bundle_id": "capp_011CZkZjLP1cWxj5EtMmdgbq",
  "read_only_repositories": [
    "acme/docs"
  ],
  "repositories": [
    "acme/api",
    "acme-labs/*"
  ],
  "type": "bundle_repositories"
}
```

## Bundles › Credentials

### List Bundle Credentials

**GET** `/v1/organizations/claude_tag/bundles/{bundle_id}/credentials`

List the credentials a Bundle holds, newest first by `created_at`. No secret is returned.

#### Path parameters

- `bundle_id: string`

  The Bundle's identifier, starting with `capp_`.

#### Query parameters

- `limit: optional number`

  Number of items to return per page, between 1 and 100. Defaults to 20.

  format: int32, maximum: 100

- `page: optional string`

  Opaque cursor from a previous response's `next_page`.

#### Headers

- `"anthropic-version": optional string`

  The version of the Claude API you want to use.

  Read more about versioning and our version history [here](https://platform.claude.com/docs/en/api/versioning?sdk=http).

- `"anthropic-beta": optional array of AnthropicBeta`

  This endpoint is in beta: requests must send `experimental-claude-tag-2026-10-21` in this header.

  - `string`

  - `"computer-use-2024-10-22"`

  - `"computer-use-2025-01-24"`

  - `"output-128k-2025-02-19"`

  - `"mcp-client-2025-04-04"`

  - `"mcp-client-2025-11-20"`

  - `"dev-full-thinking-2025-05-14"`

  - `"interleaved-thinking-2025-05-14"`

  - `"code-execution-2025-05-22"`

  - `"context-1m-2025-08-07"`

  - `"context-management-2025-06-27"`

  - `"model-context-window-exceeded-2025-08-26"`

  - `"fast-mode-2026-02-01"`

  - `"output-300k-2026-03-24"`

  - `"user-profiles-2026-03-24"`

  - `"user-profiles-2026-08-18"`

  - `"user-profiles-2026-09-04"`

  - `"advisor-tool-2026-03-01"`

  - `"managed-agents-2026-04-01"`

  - `"dreaming-2026-04-21"`

  - `"thinking-token-count-2026-05-13"`

  - `"server-side-fallback-2026-06-01"`

  - `"server-side-fallback-2026-07-01"`

  - `"fallback-credit-2026-06-01"`

  - `"fallback-credit-2026-07-01"`

  - `"agent-memory-2026-07-22"`

  - `"mid-conversation-tool-changes-2026-07-01"`

  - `"compact-2026-01-12"`

  - `"computer-use-2025-11-24"`

  - `"mcp-tunnels-2026-06-22"`

  - `"structured-outputs-2025-11-13"`

  - `"task-budgets-2026-03-13"`

  - `"thinking-display-updates-2026-08-18"`

  - `"mid-conversation-output-config-2026-07-01"`

  - `"thinking-binding-controls-2026-08-01"`

  - `"mid-conversation-system-clear-at-2026-08-21"`

  - `"compact-2026-09-04"`

  - `"inline-tools-2026-09-15"`

  - `"mcp-client-2026-09-15"`

  - `"ce-plugins-2026-09-01"`

  - `"spend-limit-reads-2026-09-26"`

  - `"telemetry-destinations-2026-08-11"`

  - `"webhooks-2026-10-07"`

  - `"admin-user-sign-out-2026-10-08"`

  - `"message-threads-2026-08-12"`

  - `"analytics-usage-cost-2026-08-24"`

  - `"experimental-claude-tag-2026-10-21"`

  - `"admin-ip-allowlist-2026-10-22"`

  - `"ce-claude-code-managed-settings-2026-10-06"`

  - `"ce-connectors-2026-09-16"`

  - `"ce-project-tags-2026-10-09"`

  - `"efs-2026-10-01"`

  - `"google-managed-data-controls-2026-09-01"`

  - `"mcp-client-2026-11-21"`

  - `"platform-efs-attestation-2026-11-05"`

  - `"resumption-2026-10-08"`

  - `"thinking-display-titles-2026-12-01"`

  - `"user-profiles-billing-2026-10-01"`

#### Returns

- `data: array of BetaClaudeTagBundleCredential`

  Credentials on this page, newest first.

  - `type: "bundle_credential"`

  - `id: string`

    The credential's identifier. Starts with `apc_`.

  - `allowed_hosts: array of string`

    The hosts the credential is sent to. An entry is a hostname, or `*.` followed by a domain, which covers the hosts under that domain and not the domain itself. Never empty.

  - `auth: BetaClaudeTagBundleCredentialAuth`

    How the credential authenticates.

    - `BetaClaudeTagBundleCredentialBearerAuth object`

      The credential sends fixed headers.

      - `type: "bearer"`

      - `headers: array of BetaClaudeTagBundleCredentialHeader`

        The headers it sends. Their values are never returned.

        - `name: string`

          The header's name.

    - `BetaClaudeTagBundleCredentialBasicAuth object`

      The credential sends a username and password by HTTP Basic authentication. Neither is returned.

      - `type: "basic"`

    - `BetaClaudeTagBundleCredentialAnthropicOIDCAuth object`

      A credential of the type `anthropic_oidc`, which is managed in claude.ai.

      - `type: "anthropic_oidc"`

    - `BetaClaudeTagBundleCredentialAWSSigV4Auth object`

      A credential of the type `aws_sigv4`, which is managed in claude.ai.

      - `type: "aws_sigv4"`

    - `BetaClaudeTagBundleCredentialBodyParamAuth object`

      A credential of the type `body_param`, which is managed in claude.ai.

      - `type: "body_param"`

    - `BetaClaudeTagBundleCredentialGCPServiceAccountKeyAuth object`

      An access token that Claude Tag gets with a Google Cloud service-account key.

      - `type: "gcp_service_account_key"`

      - `scope: string`

        The scope of its access tokens.

      - `subject: string or null`

        The email address of the Google Workspace user it acts as. Null when it acts as the service account.

    - `BetaClaudeTagBundleCredentialMCPOAuthAuth object`

      A credential of the type `mcp_oauth`, which is managed in claude.ai.

      - `type: "mcp_oauth"`

    - `BetaClaudeTagBundleCredentialOAuth2AuthorizationCodeAuth object`

      A credential of the type `oauth2_authorization_code`, which is managed in claude.ai.

      - `type: "oauth2_authorization_code"`

    - `BetaClaudeTagBundleCredentialOAuth2ClientCredentialsAuth object`

      A credential of the type `oauth2_client_credentials`, which is managed in claude.ai.

      - `type: "oauth2_client_credentials"`

    - `BetaClaudeTagBundleCredentialOAuth2JWTBearerAuth object`

      An access token that Claude Tag gets with a signed JWT (RFC 7523).

      - `type: "oauth2_jwt_bearer"`

      - `audience: string`

        The JWT's `aud` claim.

      - `issuer: string`

        The JWT's `iss` claim.

      - `jwt_lifetime_seconds: number`

        How many seconds each JWT is valid.

        format: int32

      - `scope: string or null`

        The JWT's `scope` claim. Null when it has none.

      - `subject: string or null`

        The JWT's `sub` claim. Null when it has none.

      - `token_endpoint: string`

        The URL that exchanges the JWT for an access token.

    - `BetaClaudeTagBundleCredentialGCPIAPAuth object`

      A credential of the type `gcp_iap`, which is managed in claude.ai.

      - `type: "gcp_iap"`

  - `bundle_id: string`

    The Bundle's identifier. Starts with `capp_`.

  - `created_at: string`

    Time the credential was created.

    format: date-time

  - `display_name: string`

    The credential's name. Always set.

  - `last_used_at: string or null`

    Time the credential was last sent. Null when it never was. It can trail the last use.

    format: date-time

  - `path_prefixes: array of string or null`

    The starts of the paths the credential is sent to. Empty when every path is allowed. Null when `read_only` is true.

  - `read_only: boolean`

    True when this API cannot update or delete the credential. A person changes it in claude.ai.

  - `updated_at: string`

    Time of the last change to the credential.

    format: date-time

- `next_page: string or null`

  Cursor for the next page. Null on the last page.

#### Errors

Any method can also return the general [HTTP errors](https://platform.claude.com/docs/en/api/errors?sdk=http).

Each code below is the value of `error.details.error_code` in the response body.

- `api_key_scope_missing` (HTTP status 403)

  The API key lacks the scope the request needs: `read:claude_tag` for a read, `write:claude_tag` for a change.

- `claude_tag_writes_not_enabled` (HTTP status 403)

  Changes through the Claude Tag API are not enabled for the organization.

- `compliance_configuration_restricted` (HTTP status 403)

  The organization's compliance configuration does not let Claude Tag store anything new.

- `organization_level_scoped_api_key_required` (HTTP status 403)

  The credential is not a scoped API key that is bound at the organization level.

#### Example

```bash
curl https://api.anthropic.com/v1/organizations/claude_tag/bundles/$BUNDLE_ID/credentials \
    -H 'anthropic-version: 2026-10-21' \
    -H 'anthropic-beta: experimental-claude-tag-2026-10-21' \
    -H "Authorization: Bearer $ANTHROPIC_API_KEY"
```

##### Response (200)

```json
{
  "data": [
    {
      "id": "apc_01SvpyRQK3nN6eH9uhRA7n1q",
      "allowed_hosts": [
        "api.example.com"
      ],
      "auth": {
        "headers": [
          {
            "name": "Authorization"
          }
        ],
        "type": "bearer"
      },
      "bundle_id": "capp_011CZkZjLP1cWxj5EtMmdgbq",
      "created_at": "2026-12-09T18:00:00Z",
      "display_name": "Internal billing API",
      "last_used_at": null,
      "path_prefixes": [
        "/api/v1/"
      ],
      "read_only": false,
      "type": "bundle_credential",
      "updated_at": "2026-12-09T18:00:00Z"
    }
  ],
  "next_page": "next_page"
}
```

### Create Bundle Credential

**POST** `/v1/organizations/claude_tag/bundles/{bundle_id}/credentials`

Add a credential to a Bundle. Sessions that use the Bundle can then reach the credential's hosts and paths with any HTTP method. Claude Tag adds the credential to those requests. In an Anthropic-hosted environment, this does not apply to Claude's fetch tool or to API requests and Git operations on GitHub. The secret is not tried against the service, and no response returns it. The request can be sent again after a timeout or a 5xx: it returns 409 if the credential was stored.

#### Path parameters

- `bundle_id: string`

  The Bundle's identifier, starting with `capp_`.

#### Headers

- `"anthropic-version": optional string`

  The version of the Claude API you want to use.

  Read more about versioning and our version history [here](https://platform.claude.com/docs/en/api/versioning?sdk=http).

- `"anthropic-beta": optional array of AnthropicBeta`

  This endpoint is in beta: requests must send `experimental-claude-tag-2026-10-21` in this header.

  - `string`

  - `"computer-use-2024-10-22"`

  - `"computer-use-2025-01-24"`

  - `"output-128k-2025-02-19"`

  - `"mcp-client-2025-04-04"`

  - `"mcp-client-2025-11-20"`

  - `"dev-full-thinking-2025-05-14"`

  - `"interleaved-thinking-2025-05-14"`

  - `"code-execution-2025-05-22"`

  - `"context-1m-2025-08-07"`

  - `"context-management-2025-06-27"`

  - `"model-context-window-exceeded-2025-08-26"`

  - `"fast-mode-2026-02-01"`

  - `"output-300k-2026-03-24"`

  - `"user-profiles-2026-03-24"`

  - `"user-profiles-2026-08-18"`

  - `"user-profiles-2026-09-04"`

  - `"advisor-tool-2026-03-01"`

  - `"managed-agents-2026-04-01"`

  - `"dreaming-2026-04-21"`

  - `"thinking-token-count-2026-05-13"`

  - `"server-side-fallback-2026-06-01"`

  - `"server-side-fallback-2026-07-01"`

  - `"fallback-credit-2026-06-01"`

  - `"fallback-credit-2026-07-01"`

  - `"agent-memory-2026-07-22"`

  - `"mid-conversation-tool-changes-2026-07-01"`

  - `"compact-2026-01-12"`

  - `"computer-use-2025-11-24"`

  - `"mcp-tunnels-2026-06-22"`

  - `"structured-outputs-2025-11-13"`

  - `"task-budgets-2026-03-13"`

  - `"thinking-display-updates-2026-08-18"`

  - `"mid-conversation-output-config-2026-07-01"`

  - `"thinking-binding-controls-2026-08-01"`

  - `"mid-conversation-system-clear-at-2026-08-21"`

  - `"compact-2026-09-04"`

  - `"inline-tools-2026-09-15"`

  - `"mcp-client-2026-09-15"`

  - `"ce-plugins-2026-09-01"`

  - `"spend-limit-reads-2026-09-26"`

  - `"telemetry-destinations-2026-08-11"`

  - `"webhooks-2026-10-07"`

  - `"admin-user-sign-out-2026-10-08"`

  - `"message-threads-2026-08-12"`

  - `"analytics-usage-cost-2026-08-24"`

  - `"experimental-claude-tag-2026-10-21"`

  - `"admin-ip-allowlist-2026-10-22"`

  - `"ce-claude-code-managed-settings-2026-10-06"`

  - `"ce-connectors-2026-09-16"`

  - `"ce-project-tags-2026-10-09"`

  - `"efs-2026-10-01"`

  - `"google-managed-data-controls-2026-09-01"`

  - `"mcp-client-2026-11-21"`

  - `"platform-efs-attestation-2026-11-05"`

  - `"resumption-2026-10-08"`

  - `"thinking-display-titles-2026-12-01"`

  - `"user-profiles-billing-2026-10-01"`

#### Body parameters

- `allowed_hosts: array of string`

  The hosts to send the credential to. 1 to 100 entries. An entry is a hostname, or `*.` followed by a domain.

- `auth: BetaClaudeTagBundleCredentialAuthParam`

  How the credential authenticates.

  - `BetaClaudeTagBundleCredentialBearerAuthParam object`

    Send fixed headers. Each replaces a header of the same name that the session sent.

    - `type: "bearer"`

    - `headers: array of BetaClaudeTagBundleCredentialHeaderParam`

      The headers to send, 1 to 16.

      - `name: string`

        An HTTP header name, up to 128 bytes.

      - `value: string`

        The header's whole value, with any scheme, as in `Bearer sk_...`. Up to 8,192 bytes. Never returned.

  - `BetaClaudeTagBundleCredentialBasicAuthParam object`

    Send a username and password by HTTP Basic authentication.

    - `type: "basic"`

    - `password: string`

      The password, up to 8,192 bytes. It can be empty. Never returned.

    - `username: string`

      The username, 1 to 512 bytes. Never returned.

  - `BetaClaudeTagBundleCredentialGCPServiceAccountKeyAuthParam object`

    Send an access token that Claude Tag gets with a Google Cloud service-account key.

    - `type: "gcp_service_account_key"`

    - `key: string`

      The JSON key file of a Google Cloud service account. Never returned.

    - `scope: string`

      One or more OAuth scopes, separated by spaces.

    - `subject: optional string or null`

      The email address of the Google Workspace user to act as. Null acts as the service account.

  - `BetaClaudeTagBundleCredentialOAuth2JWTBearerAuthParam object`

    Send an access token that Claude Tag gets with a signed JWT (RFC 7523).

    - `type: "oauth2_jwt_bearer"`

    - `audience: string`

      The JWT's `aud` claim.

    - `issuer: string`

      The JWT's `iss` claim.

    - `private_key: string`

      An unencrypted RSA private key in PEM format. Never returned.

    - `token_endpoint: string`

      The HTTPS URL that exchanges the JWT for an access token.

    - `jwt_lifetime_seconds: optional number or null`

      How many seconds each JWT is valid, 1 to 3,600. Defaults to 300.

      format: int32

    - `scope: optional string or null`

      The JWT's `scope` claim. Null sends none.

    - `subject: optional string or null`

      The JWT's `sub` claim. Null sends none.

- `display_name: string`

  A single-line name, up to 255 characters.

- `path_prefixes: optional array of string or null`

  The starts of the paths to send the credential to. Up to 8 entries of up to 128 bytes, each starting with `/`. Null or an empty list allows every path.

#### Returns

- `BetaClaudeTagBundleCredential object`

  A secret a Bundle holds for an outside service. Claude Tag adds it to the requests that a session sends to that service, and does not give it to the session.

  - `type: "bundle_credential"`

  - `id: string`

    The credential's identifier. Starts with `apc_`.

  - `allowed_hosts: array of string`

    The hosts the credential is sent to. An entry is a hostname, or `*.` followed by a domain, which covers the hosts under that domain and not the domain itself. Never empty.

  - `auth: BetaClaudeTagBundleCredentialAuth`

    How the credential authenticates.

    - `BetaClaudeTagBundleCredentialBearerAuth object`

      The credential sends fixed headers.

      - `type: "bearer"`

      - `headers: array of BetaClaudeTagBundleCredentialHeader`

        The headers it sends. Their values are never returned.

        - `name: string`

          The header's name.

    - `BetaClaudeTagBundleCredentialBasicAuth object`

      The credential sends a username and password by HTTP Basic authentication. Neither is returned.

      - `type: "basic"`

    - `BetaClaudeTagBundleCredentialAnthropicOIDCAuth object`

      A credential of the type `anthropic_oidc`, which is managed in claude.ai.

      - `type: "anthropic_oidc"`

    - `BetaClaudeTagBundleCredentialAWSSigV4Auth object`

      A credential of the type `aws_sigv4`, which is managed in claude.ai.

      - `type: "aws_sigv4"`

    - `BetaClaudeTagBundleCredentialBodyParamAuth object`

      A credential of the type `body_param`, which is managed in claude.ai.

      - `type: "body_param"`

    - `BetaClaudeTagBundleCredentialGCPServiceAccountKeyAuth object`

      An access token that Claude Tag gets with a Google Cloud service-account key.

      - `type: "gcp_service_account_key"`

      - `scope: string`

        The scope of its access tokens.

      - `subject: string or null`

        The email address of the Google Workspace user it acts as. Null when it acts as the service account.

    - `BetaClaudeTagBundleCredentialMCPOAuthAuth object`

      A credential of the type `mcp_oauth`, which is managed in claude.ai.

      - `type: "mcp_oauth"`

    - `BetaClaudeTagBundleCredentialOAuth2AuthorizationCodeAuth object`

      A credential of the type `oauth2_authorization_code`, which is managed in claude.ai.

      - `type: "oauth2_authorization_code"`

    - `BetaClaudeTagBundleCredentialOAuth2ClientCredentialsAuth object`

      A credential of the type `oauth2_client_credentials`, which is managed in claude.ai.

      - `type: "oauth2_client_credentials"`

    - `BetaClaudeTagBundleCredentialOAuth2JWTBearerAuth object`

      An access token that Claude Tag gets with a signed JWT (RFC 7523).

      - `type: "oauth2_jwt_bearer"`

      - `audience: string`

        The JWT's `aud` claim.

      - `issuer: string`

        The JWT's `iss` claim.

      - `jwt_lifetime_seconds: number`

        How many seconds each JWT is valid.

        format: int32

      - `scope: string or null`

        The JWT's `scope` claim. Null when it has none.

      - `subject: string or null`

        The JWT's `sub` claim. Null when it has none.

      - `token_endpoint: string`

        The URL that exchanges the JWT for an access token.

    - `BetaClaudeTagBundleCredentialGCPIAPAuth object`

      A credential of the type `gcp_iap`, which is managed in claude.ai.

      - `type: "gcp_iap"`

  - `bundle_id: string`

    The Bundle's identifier. Starts with `capp_`.

  - `created_at: string`

    Time the credential was created.

    format: date-time

  - `display_name: string`

    The credential's name. Always set.

  - `last_used_at: string or null`

    Time the credential was last sent. Null when it never was. It can trail the last use.

    format: date-time

  - `path_prefixes: array of string or null`

    The starts of the paths the credential is sent to. Empty when every path is allowed. Null when `read_only` is true.

  - `read_only: boolean`

    True when this API cannot update or delete the credential. A person changes it in claude.ai.

  - `updated_at: string`

    Time of the last change to the credential.

    format: date-time

#### Errors

Any method can also return the general [HTTP errors](https://platform.claude.com/docs/en/api/errors?sdk=http).

Each code below is the value of `error.details.error_code` in the response body.

- `bundle_attachment_not_supported` (HTTP status 400)

  The Bundle has an attachment this API does not support editing, so the Bundle can be changed only in claude.ai.

- `bundle_on_call` (HTTP status 400)

  This Bundle is managed in claude.ai and can't be changed through the API.

- `cmek_not_ruled_out` (HTTP status 400)

  The request is not supported for an organization that may use customer-managed encryption keys.

- `cmek_operation_unsupported` (HTTP status 400)

  The request is not supported for an organization that uses customer-managed encryption keys.

- `credential_auth_required` (HTTP status 400)

  The update lets the credential match a request that it did not match before, or changes a setting in `auth`, and leaves the secret out.

- `credential_host_not_allowed` (HTTP status 400)

  The request includes a host that no credential may reach.

- `credential_host_restricted` (HTTP status 400)

  The organization has a network rule that blocks requests to a host in the request or requires approval for them.

- `credential_limit_exceeded` (HTTP status 400)

  The Bundle holds as many credentials as it can. Only a create returns this.

- `api_key_scope_missing` (HTTP status 403)

  The API key lacks the scope the request needs: `read:claude_tag` for a read, `write:claude_tag` for a change.

- `claude_tag_writes_not_enabled` (HTTP status 403)

  Changes through the Claude Tag API are not enabled for the organization.

- `compliance_configuration_restricted` (HTTP status 403)

  The organization's compliance configuration does not let Claude Tag store anything new.

- `organization_level_scoped_api_key_required` (HTTP status 403)

  The credential is not a scoped API key that is bound at the organization level.

- `remote_sessions_not_enabled` (HTTP status 403)

  Remote sessions are not enabled for the organization.

- `credential_already_exists` (HTTP status 409)

  Another credential of the Bundle has the same `allowed_hosts` and `path_prefixes`.

- `credential_host_in_use` (HTTP status 409)

  `allowed_hosts` covers a host that a read-only credential of the Bundle also covers.

#### Example

```bash
curl https://api.anthropic.com/v1/organizations/claude_tag/bundles/$BUNDLE_ID/credentials \
    -H 'Content-Type: application/json' \
    -H 'anthropic-version: 2026-10-21' \
    -H 'anthropic-beta: experimental-claude-tag-2026-10-21' \
    -H "Authorization: Bearer $ANTHROPIC_API_KEY" \
    -d '{
          "allowed_hosts": [
            "api.example.com"
          ],
          "auth": {
            "headers": [
              {
                "name": "Authorization",
                "value": "Bearer YOUR_TOKEN"
              }
            ],
            "type": "bearer"
          },
          "display_name": "Internal billing API"
        }'
```

##### Response (200)

```json
{
  "id": "apc_01SvpyRQK3nN6eH9uhRA7n1q",
  "allowed_hosts": [
    "api.example.com"
  ],
  "auth": {
    "headers": [
      {
        "name": "Authorization"
      }
    ],
    "type": "bearer"
  },
  "bundle_id": "capp_011CZkZjLP1cWxj5EtMmdgbq",
  "created_at": "2026-12-09T18:00:00Z",
  "display_name": "Internal billing API",
  "last_used_at": null,
  "path_prefixes": [
    "/api/v1/"
  ],
  "read_only": false,
  "type": "bundle_credential",
  "updated_at": "2026-12-09T18:00:00Z"
}
```

### Get Bundle Credential

**GET** `/v1/organizations/claude_tag/bundles/{bundle_id}/credentials/{credential_id}`

Get one credential of a Bundle. No secret is returned.

#### Path parameters

- `bundle_id: string`

  The Bundle's identifier, starting with `capp_`.

- `credential_id: string`

  The credential's identifier, starting with `apc_`.

#### Headers

- `"anthropic-version": optional string`

  The version of the Claude API you want to use.

  Read more about versioning and our version history [here](https://platform.claude.com/docs/en/api/versioning?sdk=http).

- `"anthropic-beta": optional array of AnthropicBeta`

  This endpoint is in beta: requests must send `experimental-claude-tag-2026-10-21` in this header.

  - `string`

  - `"computer-use-2024-10-22"`

  - `"computer-use-2025-01-24"`

  - `"output-128k-2025-02-19"`

  - `"mcp-client-2025-04-04"`

  - `"mcp-client-2025-11-20"`

  - `"dev-full-thinking-2025-05-14"`

  - `"interleaved-thinking-2025-05-14"`

  - `"code-execution-2025-05-22"`

  - `"context-1m-2025-08-07"`

  - `"context-management-2025-06-27"`

  - `"model-context-window-exceeded-2025-08-26"`

  - `"fast-mode-2026-02-01"`

  - `"output-300k-2026-03-24"`

  - `"user-profiles-2026-03-24"`

  - `"user-profiles-2026-08-18"`

  - `"user-profiles-2026-09-04"`

  - `"advisor-tool-2026-03-01"`

  - `"managed-agents-2026-04-01"`

  - `"dreaming-2026-04-21"`

  - `"thinking-token-count-2026-05-13"`

  - `"server-side-fallback-2026-06-01"`

  - `"server-side-fallback-2026-07-01"`

  - `"fallback-credit-2026-06-01"`

  - `"fallback-credit-2026-07-01"`

  - `"agent-memory-2026-07-22"`

  - `"mid-conversation-tool-changes-2026-07-01"`

  - `"compact-2026-01-12"`

  - `"computer-use-2025-11-24"`

  - `"mcp-tunnels-2026-06-22"`

  - `"structured-outputs-2025-11-13"`

  - `"task-budgets-2026-03-13"`

  - `"thinking-display-updates-2026-08-18"`

  - `"mid-conversation-output-config-2026-07-01"`

  - `"thinking-binding-controls-2026-08-01"`

  - `"mid-conversation-system-clear-at-2026-08-21"`

  - `"compact-2026-09-04"`

  - `"inline-tools-2026-09-15"`

  - `"mcp-client-2026-09-15"`

  - `"ce-plugins-2026-09-01"`

  - `"spend-limit-reads-2026-09-26"`

  - `"telemetry-destinations-2026-08-11"`

  - `"webhooks-2026-10-07"`

  - `"admin-user-sign-out-2026-10-08"`

  - `"message-threads-2026-08-12"`

  - `"analytics-usage-cost-2026-08-24"`

  - `"experimental-claude-tag-2026-10-21"`

  - `"admin-ip-allowlist-2026-10-22"`

  - `"ce-claude-code-managed-settings-2026-10-06"`

  - `"ce-connectors-2026-09-16"`

  - `"ce-project-tags-2026-10-09"`

  - `"efs-2026-10-01"`

  - `"google-managed-data-controls-2026-09-01"`

  - `"mcp-client-2026-11-21"`

  - `"platform-efs-attestation-2026-11-05"`

  - `"resumption-2026-10-08"`

  - `"thinking-display-titles-2026-12-01"`

  - `"user-profiles-billing-2026-10-01"`

#### Returns

- `BetaClaudeTagBundleCredential object`

  A secret a Bundle holds for an outside service. Claude Tag adds it to the requests that a session sends to that service, and does not give it to the session.

  - `type: "bundle_credential"`

  - `id: string`

    The credential's identifier. Starts with `apc_`.

  - `allowed_hosts: array of string`

    The hosts the credential is sent to. An entry is a hostname, or `*.` followed by a domain, which covers the hosts under that domain and not the domain itself. Never empty.

  - `auth: BetaClaudeTagBundleCredentialAuth`

    How the credential authenticates.

    - `BetaClaudeTagBundleCredentialBearerAuth object`

      The credential sends fixed headers.

      - `type: "bearer"`

      - `headers: array of BetaClaudeTagBundleCredentialHeader`

        The headers it sends. Their values are never returned.

        - `name: string`

          The header's name.

    - `BetaClaudeTagBundleCredentialBasicAuth object`

      The credential sends a username and password by HTTP Basic authentication. Neither is returned.

      - `type: "basic"`

    - `BetaClaudeTagBundleCredentialAnthropicOIDCAuth object`

      A credential of the type `anthropic_oidc`, which is managed in claude.ai.

      - `type: "anthropic_oidc"`

    - `BetaClaudeTagBundleCredentialAWSSigV4Auth object`

      A credential of the type `aws_sigv4`, which is managed in claude.ai.

      - `type: "aws_sigv4"`

    - `BetaClaudeTagBundleCredentialBodyParamAuth object`

      A credential of the type `body_param`, which is managed in claude.ai.

      - `type: "body_param"`

    - `BetaClaudeTagBundleCredentialGCPServiceAccountKeyAuth object`

      An access token that Claude Tag gets with a Google Cloud service-account key.

      - `type: "gcp_service_account_key"`

      - `scope: string`

        The scope of its access tokens.

      - `subject: string or null`

        The email address of the Google Workspace user it acts as. Null when it acts as the service account.

    - `BetaClaudeTagBundleCredentialMCPOAuthAuth object`

      A credential of the type `mcp_oauth`, which is managed in claude.ai.

      - `type: "mcp_oauth"`

    - `BetaClaudeTagBundleCredentialOAuth2AuthorizationCodeAuth object`

      A credential of the type `oauth2_authorization_code`, which is managed in claude.ai.

      - `type: "oauth2_authorization_code"`

    - `BetaClaudeTagBundleCredentialOAuth2ClientCredentialsAuth object`

      A credential of the type `oauth2_client_credentials`, which is managed in claude.ai.

      - `type: "oauth2_client_credentials"`

    - `BetaClaudeTagBundleCredentialOAuth2JWTBearerAuth object`

      An access token that Claude Tag gets with a signed JWT (RFC 7523).

      - `type: "oauth2_jwt_bearer"`

      - `audience: string`

        The JWT's `aud` claim.

      - `issuer: string`

        The JWT's `iss` claim.

      - `jwt_lifetime_seconds: number`

        How many seconds each JWT is valid.

        format: int32

      - `scope: string or null`

        The JWT's `scope` claim. Null when it has none.

      - `subject: string or null`

        The JWT's `sub` claim. Null when it has none.

      - `token_endpoint: string`

        The URL that exchanges the JWT for an access token.

    - `BetaClaudeTagBundleCredentialGCPIAPAuth object`

      A credential of the type `gcp_iap`, which is managed in claude.ai.

      - `type: "gcp_iap"`

  - `bundle_id: string`

    The Bundle's identifier. Starts with `capp_`.

  - `created_at: string`

    Time the credential was created.

    format: date-time

  - `display_name: string`

    The credential's name. Always set.

  - `last_used_at: string or null`

    Time the credential was last sent. Null when it never was. It can trail the last use.

    format: date-time

  - `path_prefixes: array of string or null`

    The starts of the paths the credential is sent to. Empty when every path is allowed. Null when `read_only` is true.

  - `read_only: boolean`

    True when this API cannot update or delete the credential. A person changes it in claude.ai.

  - `updated_at: string`

    Time of the last change to the credential.

    format: date-time

#### Errors

Any method can also return the general [HTTP errors](https://platform.claude.com/docs/en/api/errors?sdk=http).

Each code below is the value of `error.details.error_code` in the response body.

- `api_key_scope_missing` (HTTP status 403)

  The API key lacks the scope the request needs: `read:claude_tag` for a read, `write:claude_tag` for a change.

- `claude_tag_writes_not_enabled` (HTTP status 403)

  Changes through the Claude Tag API are not enabled for the organization.

- `compliance_configuration_restricted` (HTTP status 403)

  The organization's compliance configuration does not let Claude Tag store anything new.

- `organization_level_scoped_api_key_required` (HTTP status 403)

  The credential is not a scoped API key that is bound at the organization level.

#### Example

```bash
curl https://api.anthropic.com/v1/organizations/claude_tag/bundles/$BUNDLE_ID/credentials/$CREDENTIAL_ID \
    -H 'anthropic-version: 2026-10-21' \
    -H 'anthropic-beta: experimental-claude-tag-2026-10-21' \
    -H "Authorization: Bearer $ANTHROPIC_API_KEY"
```

##### Response (200)

```json
{
  "id": "apc_01SvpyRQK3nN6eH9uhRA7n1q",
  "allowed_hosts": [
    "api.example.com"
  ],
  "auth": {
    "headers": [
      {
        "name": "Authorization"
      }
    ],
    "type": "bearer"
  },
  "bundle_id": "capp_011CZkZjLP1cWxj5EtMmdgbq",
  "created_at": "2026-12-09T18:00:00Z",
  "display_name": "Internal billing API",
  "last_used_at": null,
  "path_prefixes": [
    "/api/v1/"
  ],
  "read_only": false,
  "type": "bundle_credential",
  "updated_at": "2026-12-09T18:00:00Z"
}
```

### Update Bundle Credential

**POST** `/v1/organizations/claude_tag/bundles/{bundle_id}/credentials/{credential_id}`

Change a credential of a Bundle. It keeps its identifier. If any field is refused, no field is stored. A field left out is unchanged. You must include the secret if the update lets the credential match requests that it did not match before or changes a setting in `auth`. A credential whose `read_only` is true is changed in claude.ai.

#### Path parameters

- `bundle_id: string`

  The Bundle's identifier, starting with `capp_`.

- `credential_id: string`

  The credential's identifier, starting with `apc_`.

#### Headers

- `"anthropic-version": optional string`

  The version of the Claude API you want to use.

  Read more about versioning and our version history [here](https://platform.claude.com/docs/en/api/versioning?sdk=http).

- `"anthropic-beta": optional array of AnthropicBeta`

  This endpoint is in beta: requests must send `experimental-claude-tag-2026-10-21` in this header.

  - `string`

  - `"computer-use-2024-10-22"`

  - `"computer-use-2025-01-24"`

  - `"output-128k-2025-02-19"`

  - `"mcp-client-2025-04-04"`

  - `"mcp-client-2025-11-20"`

  - `"dev-full-thinking-2025-05-14"`

  - `"interleaved-thinking-2025-05-14"`

  - `"code-execution-2025-05-22"`

  - `"context-1m-2025-08-07"`

  - `"context-management-2025-06-27"`

  - `"model-context-window-exceeded-2025-08-26"`

  - `"fast-mode-2026-02-01"`

  - `"output-300k-2026-03-24"`

  - `"user-profiles-2026-03-24"`

  - `"user-profiles-2026-08-18"`

  - `"user-profiles-2026-09-04"`

  - `"advisor-tool-2026-03-01"`

  - `"managed-agents-2026-04-01"`

  - `"dreaming-2026-04-21"`

  - `"thinking-token-count-2026-05-13"`

  - `"server-side-fallback-2026-06-01"`

  - `"server-side-fallback-2026-07-01"`

  - `"fallback-credit-2026-06-01"`

  - `"fallback-credit-2026-07-01"`

  - `"agent-memory-2026-07-22"`

  - `"mid-conversation-tool-changes-2026-07-01"`

  - `"compact-2026-01-12"`

  - `"computer-use-2025-11-24"`

  - `"mcp-tunnels-2026-06-22"`

  - `"structured-outputs-2025-11-13"`

  - `"task-budgets-2026-03-13"`

  - `"thinking-display-updates-2026-08-18"`

  - `"mid-conversation-output-config-2026-07-01"`

  - `"thinking-binding-controls-2026-08-01"`

  - `"mid-conversation-system-clear-at-2026-08-21"`

  - `"compact-2026-09-04"`

  - `"inline-tools-2026-09-15"`

  - `"mcp-client-2026-09-15"`

  - `"ce-plugins-2026-09-01"`

  - `"spend-limit-reads-2026-09-26"`

  - `"telemetry-destinations-2026-08-11"`

  - `"webhooks-2026-10-07"`

  - `"admin-user-sign-out-2026-10-08"`

  - `"message-threads-2026-08-12"`

  - `"analytics-usage-cost-2026-08-24"`

  - `"experimental-claude-tag-2026-10-21"`

  - `"admin-ip-allowlist-2026-10-22"`

  - `"ce-claude-code-managed-settings-2026-10-06"`

  - `"ce-connectors-2026-09-16"`

  - `"ce-project-tags-2026-10-09"`

  - `"efs-2026-10-01"`

  - `"google-managed-data-controls-2026-09-01"`

  - `"mcp-client-2026-11-21"`

  - `"platform-efs-attestation-2026-11-05"`

  - `"resumption-2026-10-08"`

  - `"thinking-display-titles-2026-12-01"`

  - `"user-profiles-billing-2026-10-01"`

#### Body parameters

- `allowed_hosts: optional array of string`

  The hosts to send the credential to, as the whole list. 1 to 100 entries. An entry is a hostname, or `*.` followed by a domain.

- `auth: optional BetaClaudeTagBundleCredentialAuthUpdate`

  How the credential authenticates. Its `type` must match the credential's. For `bearer` and `basic`, it replaces the whole object. For `gcp_service_account_key` and `oauth2_jwt_bearer`, a field left out is unchanged.

  - `BetaClaudeTagBundleCredentialBearerAuthParam object`

    Send fixed headers. Each replaces a header of the same name that the session sent.

    - `type: "bearer"`

    - `headers: array of BetaClaudeTagBundleCredentialHeaderParam`

      The headers to send, 1 to 16.

      - `name: string`

        An HTTP header name, up to 128 bytes.

      - `value: string`

        The header's whole value, with any scheme, as in `Bearer sk_...`. Up to 8,192 bytes. Never returned.

  - `BetaClaudeTagBundleCredentialBasicAuthParam object`

    Send a username and password by HTTP Basic authentication.

    - `type: "basic"`

    - `password: string`

      The password, up to 8,192 bytes. It can be empty. Never returned.

    - `username: string`

      The username, 1 to 512 bytes. Never returned.

  - `BetaClaudeTagBundleCredentialGCPServiceAccountKeyAuthUpdate object`

    Send an access token that Claude Tag gets with a Google Cloud service-account key. A field left out is unchanged.

    - `type: "gcp_service_account_key"`

    - `key: optional string`

      The JSON key file of a Google Cloud service account. Required when the update changes another field of `auth` or lets the credential match requests that it did not match before. Never returned.

    - `scope: optional string`

      One or more OAuth scopes, separated by spaces.

    - `subject: optional string or null`

      The email address of the Google Workspace user to act as. Null acts as the service account.

  - `BetaClaudeTagBundleCredentialOAuth2JWTBearerAuthUpdate object`

    Send an access token that Claude Tag gets with a signed JWT (RFC 7523). A field left out is unchanged.

    - `type: "oauth2_jwt_bearer"`

    - `audience: optional string`

      The JWT's `aud` claim.

    - `issuer: optional string`

      The JWT's `iss` claim.

    - `jwt_lifetime_seconds: optional number or null`

      How many seconds each JWT is valid, 1 to 3,600. Null resets it to 300.

      format: int32

    - `private_key: optional string`

      An unencrypted RSA private key in PEM format. Required when the update changes another field of `auth` or lets the credential match requests that it did not match before. A new key sent alone keeps the current `token_endpoint`, so check that URL first. Never returned.

    - `scope: optional string or null`

      The JWT's `scope` claim. Null sends none.

    - `subject: optional string or null`

      The JWT's `sub` claim. Null sends none.

    - `token_endpoint: optional string`

      The HTTPS URL that exchanges the JWT for an access token.

- `display_name: optional string`

  A single-line name, up to 255 characters.

- `path_prefixes: optional array of string or null`

  The starts of the paths to send the credential to, as the whole list. Up to 8 entries of up to 128 bytes, each starting with `/`. Null or an empty list allows every path.

#### Returns

- `BetaClaudeTagBundleCredential object`

  A secret a Bundle holds for an outside service. Claude Tag adds it to the requests that a session sends to that service, and does not give it to the session.

  - `type: "bundle_credential"`

  - `id: string`

    The credential's identifier. Starts with `apc_`.

  - `allowed_hosts: array of string`

    The hosts the credential is sent to. An entry is a hostname, or `*.` followed by a domain, which covers the hosts under that domain and not the domain itself. Never empty.

  - `auth: BetaClaudeTagBundleCredentialAuth`

    How the credential authenticates.

    - `BetaClaudeTagBundleCredentialBearerAuth object`

      The credential sends fixed headers.

      - `type: "bearer"`

      - `headers: array of BetaClaudeTagBundleCredentialHeader`

        The headers it sends. Their values are never returned.

        - `name: string`

          The header's name.

    - `BetaClaudeTagBundleCredentialBasicAuth object`

      The credential sends a username and password by HTTP Basic authentication. Neither is returned.

      - `type: "basic"`

    - `BetaClaudeTagBundleCredentialAnthropicOIDCAuth object`

      A credential of the type `anthropic_oidc`, which is managed in claude.ai.

      - `type: "anthropic_oidc"`

    - `BetaClaudeTagBundleCredentialAWSSigV4Auth object`

      A credential of the type `aws_sigv4`, which is managed in claude.ai.

      - `type: "aws_sigv4"`

    - `BetaClaudeTagBundleCredentialBodyParamAuth object`

      A credential of the type `body_param`, which is managed in claude.ai.

      - `type: "body_param"`

    - `BetaClaudeTagBundleCredentialGCPServiceAccountKeyAuth object`

      An access token that Claude Tag gets with a Google Cloud service-account key.

      - `type: "gcp_service_account_key"`

      - `scope: string`

        The scope of its access tokens.

      - `subject: string or null`

        The email address of the Google Workspace user it acts as. Null when it acts as the service account.

    - `BetaClaudeTagBundleCredentialMCPOAuthAuth object`

      A credential of the type `mcp_oauth`, which is managed in claude.ai.

      - `type: "mcp_oauth"`

    - `BetaClaudeTagBundleCredentialOAuth2AuthorizationCodeAuth object`

      A credential of the type `oauth2_authorization_code`, which is managed in claude.ai.

      - `type: "oauth2_authorization_code"`

    - `BetaClaudeTagBundleCredentialOAuth2ClientCredentialsAuth object`

      A credential of the type `oauth2_client_credentials`, which is managed in claude.ai.

      - `type: "oauth2_client_credentials"`

    - `BetaClaudeTagBundleCredentialOAuth2JWTBearerAuth object`

      An access token that Claude Tag gets with a signed JWT (RFC 7523).

      - `type: "oauth2_jwt_bearer"`

      - `audience: string`

        The JWT's `aud` claim.

      - `issuer: string`

        The JWT's `iss` claim.

      - `jwt_lifetime_seconds: number`

        How many seconds each JWT is valid.

        format: int32

      - `scope: string or null`

        The JWT's `scope` claim. Null when it has none.

      - `subject: string or null`

        The JWT's `sub` claim. Null when it has none.

      - `token_endpoint: string`

        The URL that exchanges the JWT for an access token.

    - `BetaClaudeTagBundleCredentialGCPIAPAuth object`

      A credential of the type `gcp_iap`, which is managed in claude.ai.

      - `type: "gcp_iap"`

  - `bundle_id: string`

    The Bundle's identifier. Starts with `capp_`.

  - `created_at: string`

    Time the credential was created.

    format: date-time

  - `display_name: string`

    The credential's name. Always set.

  - `last_used_at: string or null`

    Time the credential was last sent. Null when it never was. It can trail the last use.

    format: date-time

  - `path_prefixes: array of string or null`

    The starts of the paths the credential is sent to. Empty when every path is allowed. Null when `read_only` is true.

  - `read_only: boolean`

    True when this API cannot update or delete the credential. A person changes it in claude.ai.

  - `updated_at: string`

    Time of the last change to the credential.

    format: date-time

#### Errors

Any method can also return the general [HTTP errors](https://platform.claude.com/docs/en/api/errors?sdk=http).

Each code below is the value of `error.details.error_code` in the response body.

- `bundle_attachment_not_supported` (HTTP status 400)

  The Bundle has an attachment this API does not support editing, so the Bundle can be changed only in claude.ai.

- `bundle_on_call` (HTTP status 400)

  This Bundle is managed in claude.ai and can't be changed through the API.

- `cmek_not_ruled_out` (HTTP status 400)

  The request is not supported for an organization that may use customer-managed encryption keys.

- `cmek_operation_unsupported` (HTTP status 400)

  The request is not supported for an organization that uses customer-managed encryption keys.

- `credential_auth_required` (HTTP status 400)

  The update lets the credential match a request that it did not match before, or changes a setting in `auth`, and leaves the secret out.

- `credential_host_not_allowed` (HTTP status 400)

  The request includes a host that no credential may reach.

- `credential_host_restricted` (HTTP status 400)

  The organization has a network rule that blocks requests to a host in the request or requires approval for them.

- `credential_limit_exceeded` (HTTP status 400)

  The Bundle holds as many credentials as it can. Only a create returns this.

- `credential_read_only` (HTTP status 400)

  The credential is read-only: it is changed in claude.ai.

- `api_key_scope_missing` (HTTP status 403)

  The API key lacks the scope the request needs: `read:claude_tag` for a read, `write:claude_tag` for a change.

- `claude_tag_writes_not_enabled` (HTTP status 403)

  Changes through the Claude Tag API are not enabled for the organization.

- `compliance_configuration_restricted` (HTTP status 403)

  The organization's compliance configuration does not let Claude Tag store anything new.

- `organization_level_scoped_api_key_required` (HTTP status 403)

  The credential is not a scoped API key that is bound at the organization level.

- `remote_sessions_not_enabled` (HTTP status 403)

  Remote sessions are not enabled for the organization.

- `credential_already_exists` (HTTP status 409)

  Another credential of the Bundle has the same `allowed_hosts` and `path_prefixes`.

- `credential_host_in_use` (HTTP status 409)

  `allowed_hosts` covers a host that a read-only credential of the Bundle also covers.

- `slack_channel_set_up_settings_conflict` (HTTP status 409)

  The request set the channel up, and something else then changed the channel or removed it. Nothing of `settings` was stored.

#### Example

```bash
curl https://api.anthropic.com/v1/organizations/claude_tag/bundles/$BUNDLE_ID/credentials/$CREDENTIAL_ID \
    -H 'Content-Type: application/json' \
    -H 'anthropic-version: 2026-10-21' \
    -H 'anthropic-beta: experimental-claude-tag-2026-10-21' \
    -H "Authorization: Bearer $ANTHROPIC_API_KEY" \
    -d '{
          "display_name": "Internal billing API"
        }'
```

##### Response (200)

```json
{
  "id": "apc_01SvpyRQK3nN6eH9uhRA7n1q",
  "allowed_hosts": [
    "api.example.com"
  ],
  "auth": {
    "headers": [
      {
        "name": "Authorization"
      }
    ],
    "type": "bearer"
  },
  "bundle_id": "capp_011CZkZjLP1cWxj5EtMmdgbq",
  "created_at": "2026-12-09T18:00:00Z",
  "display_name": "Internal billing API",
  "last_used_at": null,
  "path_prefixes": [
    "/api/v1/"
  ],
  "read_only": false,
  "type": "bundle_credential",
  "updated_at": "2026-12-09T18:00:00Z"
}
```

### Delete Bundle Credential

**DELETE** `/v1/organizations/claude_tag/bundles/{bundle_id}/credentials/{credential_id}`

Delete a credential and the access to hosts that it gave. Claude Tag stops sending it within about a minute. This does not revoke the secret at the service. You cannot undo a deletion.

#### Path parameters

- `bundle_id: string`

  The Bundle's identifier, starting with `capp_`.

- `credential_id: string`

  The credential's identifier, starting with `apc_`.

#### Headers

- `"anthropic-version": optional string`

  The version of the Claude API you want to use.

  Read more about versioning and our version history [here](https://platform.claude.com/docs/en/api/versioning?sdk=http).

- `"anthropic-beta": optional array of AnthropicBeta`

  This endpoint is in beta: requests must send `experimental-claude-tag-2026-10-21` in this header.

  - `string`

  - `"computer-use-2024-10-22"`

  - `"computer-use-2025-01-24"`

  - `"output-128k-2025-02-19"`

  - `"mcp-client-2025-04-04"`

  - `"mcp-client-2025-11-20"`

  - `"dev-full-thinking-2025-05-14"`

  - `"interleaved-thinking-2025-05-14"`

  - `"code-execution-2025-05-22"`

  - `"context-1m-2025-08-07"`

  - `"context-management-2025-06-27"`

  - `"model-context-window-exceeded-2025-08-26"`

  - `"fast-mode-2026-02-01"`

  - `"output-300k-2026-03-24"`

  - `"user-profiles-2026-03-24"`

  - `"user-profiles-2026-08-18"`

  - `"user-profiles-2026-09-04"`

  - `"advisor-tool-2026-03-01"`

  - `"managed-agents-2026-04-01"`

  - `"dreaming-2026-04-21"`

  - `"thinking-token-count-2026-05-13"`

  - `"server-side-fallback-2026-06-01"`

  - `"server-side-fallback-2026-07-01"`

  - `"fallback-credit-2026-06-01"`

  - `"fallback-credit-2026-07-01"`

  - `"agent-memory-2026-07-22"`

  - `"mid-conversation-tool-changes-2026-07-01"`

  - `"compact-2026-01-12"`

  - `"computer-use-2025-11-24"`

  - `"mcp-tunnels-2026-06-22"`

  - `"structured-outputs-2025-11-13"`

  - `"task-budgets-2026-03-13"`

  - `"thinking-display-updates-2026-08-18"`

  - `"mid-conversation-output-config-2026-07-01"`

  - `"thinking-binding-controls-2026-08-01"`

  - `"mid-conversation-system-clear-at-2026-08-21"`

  - `"compact-2026-09-04"`

  - `"inline-tools-2026-09-15"`

  - `"mcp-client-2026-09-15"`

  - `"ce-plugins-2026-09-01"`

  - `"spend-limit-reads-2026-09-26"`

  - `"telemetry-destinations-2026-08-11"`

  - `"webhooks-2026-10-07"`

  - `"admin-user-sign-out-2026-10-08"`

  - `"message-threads-2026-08-12"`

  - `"analytics-usage-cost-2026-08-24"`

  - `"experimental-claude-tag-2026-10-21"`

  - `"admin-ip-allowlist-2026-10-22"`

  - `"ce-claude-code-managed-settings-2026-10-06"`

  - `"ce-connectors-2026-09-16"`

  - `"ce-project-tags-2026-10-09"`

  - `"efs-2026-10-01"`

  - `"google-managed-data-controls-2026-09-01"`

  - `"mcp-client-2026-11-21"`

  - `"platform-efs-attestation-2026-11-05"`

  - `"resumption-2026-10-08"`

  - `"thinking-display-titles-2026-12-01"`

  - `"user-profiles-billing-2026-10-01"`

#### Returns

- `BetaClaudeTagDeletedBundleCredential object`

  Confirms that a credential was deleted.

  - `type: "bundle_credential_deleted"`

  - `bundle_credential_id: string`

    The identifier the credential had.

#### Errors

Any method can also return the general [HTTP errors](https://platform.claude.com/docs/en/api/errors?sdk=http).

Each code below is the value of `error.details.error_code` in the response body.

- `bundle_attachment_not_supported` (HTTP status 400)

  The Bundle has an attachment this API does not support editing, so the Bundle can be changed only in claude.ai.

- `bundle_on_call` (HTTP status 400)

  This Bundle is managed in claude.ai and can't be changed through the API.

- `credential_read_only` (HTTP status 400)

  The credential is read-only: it is changed in claude.ai.

- `api_key_scope_missing` (HTTP status 403)

  The API key lacks the scope the request needs: `read:claude_tag` for a read, `write:claude_tag` for a change.

- `claude_tag_credentials_not_enabled` (HTTP status 403)

  Bundle Credentials are not enabled for the organization. An organization owner can delete the credential in claude.ai.

- `claude_tag_writes_not_enabled` (HTTP status 403)

  Changes through the Claude Tag API are not enabled for the organization.

- `compliance_configuration_restricted` (HTTP status 403)

  The organization's compliance configuration does not let Claude Tag store anything new.

- `organization_level_scoped_api_key_required` (HTTP status 403)

  The credential is not a scoped API key that is bound at the organization level.

- `slack_channel_set_up_settings_conflict` (HTTP status 409)

  The request set the channel up, and something else then changed the channel or removed it. Nothing of `settings` was stored.

#### Example

```bash
curl https://api.anthropic.com/v1/organizations/claude_tag/bundles/$BUNDLE_ID/credentials/$CREDENTIAL_ID \
    -X DELETE \
    -H 'anthropic-version: 2026-10-21' \
    -H 'anthropic-beta: experimental-claude-tag-2026-10-21' \
    -H "Authorization: Bearer $ANTHROPIC_API_KEY"
```

##### Response (200)

```json
{
  "bundle_credential_id": "bundle_credential_id",
  "type": "bundle_credential_deleted"
}
```

## Bundles › Domains

### List Bundle Domains

**GET** `/v1/organizations/claude_tag/bundles/{bundle_id}/domains`

List the hosts that a Bundle allows or blocks, newest first by `created_at`.

#### Path parameters

- `bundle_id: string`

  The Bundle's identifier, starting with `capp_`.

#### Query parameters

- `limit: optional number`

  Number of items to return per page, between 1 and 100. Defaults to 20.

  format: int32, maximum: 100

- `page: optional string`

  Opaque cursor from a previous response's `next_page`.

#### Headers

- `"anthropic-version": optional string`

  The version of the Claude API you want to use.

  Read more about versioning and our version history [here](https://platform.claude.com/docs/en/api/versioning?sdk=http).

- `"anthropic-beta": optional array of AnthropicBeta`

  This endpoint is in beta: requests must send `experimental-claude-tag-2026-10-21` in this header.

  - `string`

  - `"computer-use-2024-10-22"`

  - `"computer-use-2025-01-24"`

  - `"output-128k-2025-02-19"`

  - `"mcp-client-2025-04-04"`

  - `"mcp-client-2025-11-20"`

  - `"dev-full-thinking-2025-05-14"`

  - `"interleaved-thinking-2025-05-14"`

  - `"code-execution-2025-05-22"`

  - `"context-1m-2025-08-07"`

  - `"context-management-2025-06-27"`

  - `"model-context-window-exceeded-2025-08-26"`

  - `"fast-mode-2026-02-01"`

  - `"output-300k-2026-03-24"`

  - `"user-profiles-2026-03-24"`

  - `"user-profiles-2026-08-18"`

  - `"user-profiles-2026-09-04"`

  - `"advisor-tool-2026-03-01"`

  - `"managed-agents-2026-04-01"`

  - `"dreaming-2026-04-21"`

  - `"thinking-token-count-2026-05-13"`

  - `"server-side-fallback-2026-06-01"`

  - `"server-side-fallback-2026-07-01"`

  - `"fallback-credit-2026-06-01"`

  - `"fallback-credit-2026-07-01"`

  - `"agent-memory-2026-07-22"`

  - `"mid-conversation-tool-changes-2026-07-01"`

  - `"compact-2026-01-12"`

  - `"computer-use-2025-11-24"`

  - `"mcp-tunnels-2026-06-22"`

  - `"structured-outputs-2025-11-13"`

  - `"task-budgets-2026-03-13"`

  - `"thinking-display-updates-2026-08-18"`

  - `"mid-conversation-output-config-2026-07-01"`

  - `"thinking-binding-controls-2026-08-01"`

  - `"mid-conversation-system-clear-at-2026-08-21"`

  - `"compact-2026-09-04"`

  - `"inline-tools-2026-09-15"`

  - `"mcp-client-2026-09-15"`

  - `"ce-plugins-2026-09-01"`

  - `"spend-limit-reads-2026-09-26"`

  - `"telemetry-destinations-2026-08-11"`

  - `"webhooks-2026-10-07"`

  - `"admin-user-sign-out-2026-10-08"`

  - `"message-threads-2026-08-12"`

  - `"analytics-usage-cost-2026-08-24"`

  - `"experimental-claude-tag-2026-10-21"`

  - `"admin-ip-allowlist-2026-10-22"`

  - `"ce-claude-code-managed-settings-2026-10-06"`

  - `"ce-connectors-2026-09-16"`

  - `"ce-project-tags-2026-10-09"`

  - `"efs-2026-10-01"`

  - `"google-managed-data-controls-2026-09-01"`

  - `"mcp-client-2026-11-21"`

  - `"platform-efs-attestation-2026-11-05"`

  - `"resumption-2026-10-08"`

  - `"thinking-display-titles-2026-12-01"`

  - `"user-profiles-billing-2026-10-01"`

#### Returns

- `data: array of BetaClaudeTagBundleDomain`

  Bundle Domains on this page, newest first.

  - `type: "bundle_domain"`

  - `id: string`

    The Bundle Domain's identifier. Starts with `apr_`.

  - `action: BetaClaudeTagBundleDomainAction`

    What happens to those requests.

    - `BetaClaudeTagBundleDomainAllow object`

      Let the requests through.

      - `type: "allow"`

    - `BetaClaudeTagBundleDomainBlock object`

      Refuse the requests.

      - `type: "block"`

  - `bundle_id: string`

    The Bundle's identifier. Starts with `capp_`.

  - `created_at: string`

    Time the Bundle Domain was created.

    format: date-time

  - `match: BetaClaudeTagBundleDomainMatch`

    The requests it covers.

    - `condition: string or null`

      A CEL expression that the requests also fit. Null when there is none. This API cannot set it.

    - `hosts: array of string`

      The hosts. An entry is a hostname, or `*.` followed by a domain, which covers the hosts under that domain and not the domain itself. `["*"]` covers every host. Never empty.

    - `methods: array of BetaClaudeTagBundleDomainMethod or null`

      The HTTP methods. Null for every method.

      - `"GET"`

      - `"HEAD"`

      - `"POST"`

      - `"PUT"`

      - `"PATCH"`

      - `"DELETE"`

      - `"OPTIONS"`

    - `path_patterns: array of string or null`

      RE2 regular expressions for the paths. Null for every path.

    - `ports: array of number or null`

      The ports. Null for every port.

  - `read_only: boolean`

    True when this API cannot update or delete the Bundle Domain.

  - `updated_at: string`

    Time of the last change to the Bundle Domain.

    format: date-time

- `next_page: string or null`

  Cursor for the next page. Null on the last page.

#### Errors

Any method can also return the general [HTTP errors](https://platform.claude.com/docs/en/api/errors?sdk=http).

Each code below is the value of `error.details.error_code` in the response body.

- `api_key_scope_missing` (HTTP status 403)

  The API key lacks the scope the request needs: `read:claude_tag` for a read, `write:claude_tag` for a change.

- `claude_tag_writes_not_enabled` (HTTP status 403)

  Changes through the Claude Tag API are not enabled for the organization.

- `compliance_configuration_restricted` (HTTP status 403)

  The organization's compliance configuration does not let Claude Tag store anything new.

- `organization_level_scoped_api_key_required` (HTTP status 403)

  The credential is not a scoped API key that is bound at the organization level.

#### Example

```bash
curl https://api.anthropic.com/v1/organizations/claude_tag/bundles/$BUNDLE_ID/domains \
    -H 'anthropic-version: 2026-10-21' \
    -H 'anthropic-beta: experimental-claude-tag-2026-10-21' \
    -H "Authorization: Bearer $ANTHROPIC_API_KEY"
```

##### Response (200)

```json
{
  "data": [
    {
      "id": "apr_01SvpyRQK3nN6eH9uhRA7n1q",
      "action": {
        "type": "allow"
      },
      "bundle_id": "capp_011CZkZjLP1cWxj5EtMmdgbq",
      "created_at": "2026-12-01T17:00:00Z",
      "match": {
        "condition": null,
        "hosts": [
          "example.com"
        ],
        "methods": [
          "GET",
          "HEAD",
          "OPTIONS"
        ],
        "path_patterns": [
          "^/docs(/|$)"
        ],
        "ports": [
          443
        ]
      },
      "read_only": false,
      "type": "bundle_domain",
      "updated_at": "2026-12-01T17:00:00Z"
    }
  ],
  "next_page": "next_page"
}
```

### Create Bundle Domain

**POST** `/v1/organizations/claude_tag/bundles/{bundle_id}/domains`

Allow or block requests in the sessions that can use a Bundle. In an Anthropic-hosted environment, this does not apply to Claude's fetch tool or to API requests and Git operations on GitHub. A Bundle attached closer to the channel can override a block. Allowing a named host covers only `GET`, `HEAD`, and `OPTIONS` by default and stops other methods that only the environment allowed. The request can be sent again after a timeout or a 5xx: it returns 409 if the Bundle Domain was stored.

#### Path parameters

- `bundle_id: string`

  The Bundle's identifier, starting with `capp_`.

#### Headers

- `"anthropic-version": optional string`

  The version of the Claude API you want to use.

  Read more about versioning and our version history [here](https://platform.claude.com/docs/en/api/versioning?sdk=http).

- `"anthropic-beta": optional array of AnthropicBeta`

  This endpoint is in beta: requests must send `experimental-claude-tag-2026-10-21` in this header.

  - `string`

  - `"computer-use-2024-10-22"`

  - `"computer-use-2025-01-24"`

  - `"output-128k-2025-02-19"`

  - `"mcp-client-2025-04-04"`

  - `"mcp-client-2025-11-20"`

  - `"dev-full-thinking-2025-05-14"`

  - `"interleaved-thinking-2025-05-14"`

  - `"code-execution-2025-05-22"`

  - `"context-1m-2025-08-07"`

  - `"context-management-2025-06-27"`

  - `"model-context-window-exceeded-2025-08-26"`

  - `"fast-mode-2026-02-01"`

  - `"output-300k-2026-03-24"`

  - `"user-profiles-2026-03-24"`

  - `"user-profiles-2026-08-18"`

  - `"user-profiles-2026-09-04"`

  - `"advisor-tool-2026-03-01"`

  - `"managed-agents-2026-04-01"`

  - `"dreaming-2026-04-21"`

  - `"thinking-token-count-2026-05-13"`

  - `"server-side-fallback-2026-06-01"`

  - `"server-side-fallback-2026-07-01"`

  - `"fallback-credit-2026-06-01"`

  - `"fallback-credit-2026-07-01"`

  - `"agent-memory-2026-07-22"`

  - `"mid-conversation-tool-changes-2026-07-01"`

  - `"compact-2026-01-12"`

  - `"computer-use-2025-11-24"`

  - `"mcp-tunnels-2026-06-22"`

  - `"structured-outputs-2025-11-13"`

  - `"task-budgets-2026-03-13"`

  - `"thinking-display-updates-2026-08-18"`

  - `"mid-conversation-output-config-2026-07-01"`

  - `"thinking-binding-controls-2026-08-01"`

  - `"mid-conversation-system-clear-at-2026-08-21"`

  - `"compact-2026-09-04"`

  - `"inline-tools-2026-09-15"`

  - `"mcp-client-2026-09-15"`

  - `"ce-plugins-2026-09-01"`

  - `"spend-limit-reads-2026-09-26"`

  - `"telemetry-destinations-2026-08-11"`

  - `"webhooks-2026-10-07"`

  - `"admin-user-sign-out-2026-10-08"`

  - `"message-threads-2026-08-12"`

  - `"analytics-usage-cost-2026-08-24"`

  - `"experimental-claude-tag-2026-10-21"`

  - `"admin-ip-allowlist-2026-10-22"`

  - `"ce-claude-code-managed-settings-2026-10-06"`

  - `"ce-connectors-2026-09-16"`

  - `"ce-project-tags-2026-10-09"`

  - `"efs-2026-10-01"`

  - `"google-managed-data-controls-2026-09-01"`

  - `"mcp-client-2026-11-21"`

  - `"platform-efs-attestation-2026-11-05"`

  - `"resumption-2026-10-08"`

  - `"thinking-display-titles-2026-12-01"`

  - `"user-profiles-billing-2026-10-01"`

#### Body parameters

- `action: BetaClaudeTagBundleDomainAction`

  What happens to those requests.

  - `BetaClaudeTagBundleDomainAllow object`

    Let the requests through.

    - `type: "allow"`

  - `BetaClaudeTagBundleDomainBlock object`

    Refuse the requests.

    - `type: "block"`

- `match: BetaClaudeTagBundleDomainMatchParam`

  The requests to cover.

  - `hosts: array of string`

    The hosts. An entry is a hostname, or `*.` followed by a domain. `*.example.com` does not cover `example.com` itself. To allow every host, send `["*"]`. You cannot use `*` in a block or with other hosts.

  - `methods: optional array of BetaClaudeTagBundleDomainMethod or null`

    The HTTP methods. Null covers every method, including `POST` and `DELETE`. Defaults to `GET`, `HEAD`, and `OPTIONS` for an allow and to every method for a block.

    - `"GET"`

    - `"HEAD"`

    - `"POST"`

    - `"PUT"`

    - `"PATCH"`

    - `"DELETE"`

    - `"OPTIONS"`

  - `path_patterns: optional array of string or null`

    RE2 regular expressions for the paths. A pattern can match anywhere in the path. Null, the default, covers every path.

  - `ports: optional array of number or null`

    The port numbers. Defaults to `[443]` for an allow, and to null, which covers every port, for a block. It cannot be null for an allow.

#### Returns

- `BetaClaudeTagBundleDomain object`

  A network rule of a Bundle. It allows or blocks requests in the sessions that can use the Bundle.

  - `type: "bundle_domain"`

  - `id: string`

    The Bundle Domain's identifier. Starts with `apr_`.

  - `action: BetaClaudeTagBundleDomainAction`

    What happens to those requests.

    - `BetaClaudeTagBundleDomainAllow object`

      Let the requests through.

      - `type: "allow"`

    - `BetaClaudeTagBundleDomainBlock object`

      Refuse the requests.

      - `type: "block"`

  - `bundle_id: string`

    The Bundle's identifier. Starts with `capp_`.

  - `created_at: string`

    Time the Bundle Domain was created.

    format: date-time

  - `match: BetaClaudeTagBundleDomainMatch`

    The requests it covers.

    - `condition: string or null`

      A CEL expression that the requests also fit. Null when there is none. This API cannot set it.

    - `hosts: array of string`

      The hosts. An entry is a hostname, or `*.` followed by a domain, which covers the hosts under that domain and not the domain itself. `["*"]` covers every host. Never empty.

    - `methods: array of BetaClaudeTagBundleDomainMethod or null`

      The HTTP methods. Null for every method.

      - `"GET"`

      - `"HEAD"`

      - `"POST"`

      - `"PUT"`

      - `"PATCH"`

      - `"DELETE"`

      - `"OPTIONS"`

    - `path_patterns: array of string or null`

      RE2 regular expressions for the paths. Null for every path.

    - `ports: array of number or null`

      The ports. Null for every port.

  - `read_only: boolean`

    True when this API cannot update or delete the Bundle Domain.

  - `updated_at: string`

    Time of the last change to the Bundle Domain.

    format: date-time

#### Errors

Any method can also return the general [HTTP errors](https://platform.claude.com/docs/en/api/errors?sdk=http).

Each code below is the value of `error.details.error_code` in the response body.

- `bundle_attachment_not_supported` (HTTP status 400)

  The Bundle has an attachment this API does not support editing, so the Bundle can be changed only in claude.ai.

- `bundle_on_call` (HTTP status 400)

  This Bundle is managed in claude.ai and can't be changed through the API.

- `cmek_not_ruled_out` (HTTP status 400)

  The request is not supported for an organization that may use customer-managed encryption keys.

- `cmek_operation_unsupported` (HTTP status 400)

  The request is not supported for an organization that uses customer-managed encryption keys.

- `credential_host_restricted` (HTTP status 400)

  The organization has a network rule that blocks requests to a host in the request or requires approval for them.

- `domain_limit_exceeded` (HTTP status 400)

  The Bundle holds as many Bundle Domains as it can. Only a create returns this.

- `api_key_scope_missing` (HTTP status 403)

  The API key lacks the scope the request needs: `read:claude_tag` for a read, `write:claude_tag` for a change.

- `claude_tag_writes_not_enabled` (HTTP status 403)

  Changes through the Claude Tag API are not enabled for the organization.

- `compliance_configuration_restricted` (HTTP status 403)

  The organization's compliance configuration does not let Claude Tag store anything new.

- `organization_level_scoped_api_key_required` (HTTP status 403)

  The credential is not a scoped API key that is bound at the organization level.

- `remote_sessions_not_enabled` (HTTP status 403)

  Remote sessions are not enabled for the organization.

- `domain_already_exists` (HTTP status 409)

  Another Bundle Domain of the Bundle has the same `match` and `action`.

#### Example

```bash
curl https://api.anthropic.com/v1/organizations/claude_tag/bundles/$BUNDLE_ID/domains \
    -H 'Content-Type: application/json' \
    -H 'anthropic-version: 2026-10-21' \
    -H 'anthropic-beta: experimental-claude-tag-2026-10-21' \
    -H "Authorization: Bearer $ANTHROPIC_API_KEY" \
    -d '{
          "action": {
            "type": "allow"
          },
          "match": {
            "hosts": [
              "example.com"
            ]
          }
        }'
```

##### Response (200)

```json
{
  "id": "apr_01SvpyRQK3nN6eH9uhRA7n1q",
  "action": {
    "type": "allow"
  },
  "bundle_id": "capp_011CZkZjLP1cWxj5EtMmdgbq",
  "created_at": "2026-12-01T17:00:00Z",
  "match": {
    "condition": null,
    "hosts": [
      "example.com"
    ],
    "methods": [
      "GET",
      "HEAD",
      "OPTIONS"
    ],
    "path_patterns": [
      "^/docs(/|$)"
    ],
    "ports": [
      443
    ]
  },
  "read_only": false,
  "type": "bundle_domain",
  "updated_at": "2026-12-01T17:00:00Z"
}
```

### Get Bundle Domain

**GET** `/v1/organizations/claude_tag/bundles/{bundle_id}/domains/{domain_id}`

Get one Bundle Domain.

#### Path parameters

- `bundle_id: string`

  The Bundle's identifier, starting with `capp_`.

- `domain_id: string`

  The Bundle Domain's identifier, starting with `apr_`.

#### Headers

- `"anthropic-version": optional string`

  The version of the Claude API you want to use.

  Read more about versioning and our version history [here](https://platform.claude.com/docs/en/api/versioning?sdk=http).

- `"anthropic-beta": optional array of AnthropicBeta`

  This endpoint is in beta: requests must send `experimental-claude-tag-2026-10-21` in this header.

  - `string`

  - `"computer-use-2024-10-22"`

  - `"computer-use-2025-01-24"`

  - `"output-128k-2025-02-19"`

  - `"mcp-client-2025-04-04"`

  - `"mcp-client-2025-11-20"`

  - `"dev-full-thinking-2025-05-14"`

  - `"interleaved-thinking-2025-05-14"`

  - `"code-execution-2025-05-22"`

  - `"context-1m-2025-08-07"`

  - `"context-management-2025-06-27"`

  - `"model-context-window-exceeded-2025-08-26"`

  - `"fast-mode-2026-02-01"`

  - `"output-300k-2026-03-24"`

  - `"user-profiles-2026-03-24"`

  - `"user-profiles-2026-08-18"`

  - `"user-profiles-2026-09-04"`

  - `"advisor-tool-2026-03-01"`

  - `"managed-agents-2026-04-01"`

  - `"dreaming-2026-04-21"`

  - `"thinking-token-count-2026-05-13"`

  - `"server-side-fallback-2026-06-01"`

  - `"server-side-fallback-2026-07-01"`

  - `"fallback-credit-2026-06-01"`

  - `"fallback-credit-2026-07-01"`

  - `"agent-memory-2026-07-22"`

  - `"mid-conversation-tool-changes-2026-07-01"`

  - `"compact-2026-01-12"`

  - `"computer-use-2025-11-24"`

  - `"mcp-tunnels-2026-06-22"`

  - `"structured-outputs-2025-11-13"`

  - `"task-budgets-2026-03-13"`

  - `"thinking-display-updates-2026-08-18"`

  - `"mid-conversation-output-config-2026-07-01"`

  - `"thinking-binding-controls-2026-08-01"`

  - `"mid-conversation-system-clear-at-2026-08-21"`

  - `"compact-2026-09-04"`

  - `"inline-tools-2026-09-15"`

  - `"mcp-client-2026-09-15"`

  - `"ce-plugins-2026-09-01"`

  - `"spend-limit-reads-2026-09-26"`

  - `"telemetry-destinations-2026-08-11"`

  - `"webhooks-2026-10-07"`

  - `"admin-user-sign-out-2026-10-08"`

  - `"message-threads-2026-08-12"`

  - `"analytics-usage-cost-2026-08-24"`

  - `"experimental-claude-tag-2026-10-21"`

  - `"admin-ip-allowlist-2026-10-22"`

  - `"ce-claude-code-managed-settings-2026-10-06"`

  - `"ce-connectors-2026-09-16"`

  - `"ce-project-tags-2026-10-09"`

  - `"efs-2026-10-01"`

  - `"google-managed-data-controls-2026-09-01"`

  - `"mcp-client-2026-11-21"`

  - `"platform-efs-attestation-2026-11-05"`

  - `"resumption-2026-10-08"`

  - `"thinking-display-titles-2026-12-01"`

  - `"user-profiles-billing-2026-10-01"`

#### Returns

- `BetaClaudeTagBundleDomain object`

  A network rule of a Bundle. It allows or blocks requests in the sessions that can use the Bundle.

  - `type: "bundle_domain"`

  - `id: string`

    The Bundle Domain's identifier. Starts with `apr_`.

  - `action: BetaClaudeTagBundleDomainAction`

    What happens to those requests.

    - `BetaClaudeTagBundleDomainAllow object`

      Let the requests through.

      - `type: "allow"`

    - `BetaClaudeTagBundleDomainBlock object`

      Refuse the requests.

      - `type: "block"`

  - `bundle_id: string`

    The Bundle's identifier. Starts with `capp_`.

  - `created_at: string`

    Time the Bundle Domain was created.

    format: date-time

  - `match: BetaClaudeTagBundleDomainMatch`

    The requests it covers.

    - `condition: string or null`

      A CEL expression that the requests also fit. Null when there is none. This API cannot set it.

    - `hosts: array of string`

      The hosts. An entry is a hostname, or `*.` followed by a domain, which covers the hosts under that domain and not the domain itself. `["*"]` covers every host. Never empty.

    - `methods: array of BetaClaudeTagBundleDomainMethod or null`

      The HTTP methods. Null for every method.

      - `"GET"`

      - `"HEAD"`

      - `"POST"`

      - `"PUT"`

      - `"PATCH"`

      - `"DELETE"`

      - `"OPTIONS"`

    - `path_patterns: array of string or null`

      RE2 regular expressions for the paths. Null for every path.

    - `ports: array of number or null`

      The ports. Null for every port.

  - `read_only: boolean`

    True when this API cannot update or delete the Bundle Domain.

  - `updated_at: string`

    Time of the last change to the Bundle Domain.

    format: date-time

#### Errors

Any method can also return the general [HTTP errors](https://platform.claude.com/docs/en/api/errors?sdk=http).

Each code below is the value of `error.details.error_code` in the response body.

- `api_key_scope_missing` (HTTP status 403)

  The API key lacks the scope the request needs: `read:claude_tag` for a read, `write:claude_tag` for a change.

- `claude_tag_writes_not_enabled` (HTTP status 403)

  Changes through the Claude Tag API are not enabled for the organization.

- `compliance_configuration_restricted` (HTTP status 403)

  The organization's compliance configuration does not let Claude Tag store anything new.

- `organization_level_scoped_api_key_required` (HTTP status 403)

  The credential is not a scoped API key that is bound at the organization level.

#### Example

```bash
curl https://api.anthropic.com/v1/organizations/claude_tag/bundles/$BUNDLE_ID/domains/$DOMAIN_ID \
    -H 'anthropic-version: 2026-10-21' \
    -H 'anthropic-beta: experimental-claude-tag-2026-10-21' \
    -H "Authorization: Bearer $ANTHROPIC_API_KEY"
```

##### Response (200)

```json
{
  "id": "apr_01SvpyRQK3nN6eH9uhRA7n1q",
  "action": {
    "type": "allow"
  },
  "bundle_id": "capp_011CZkZjLP1cWxj5EtMmdgbq",
  "created_at": "2026-12-01T17:00:00Z",
  "match": {
    "condition": null,
    "hosts": [
      "example.com"
    ],
    "methods": [
      "GET",
      "HEAD",
      "OPTIONS"
    ],
    "path_patterns": [
      "^/docs(/|$)"
    ],
    "ports": [
      443
    ]
  },
  "read_only": false,
  "type": "bundle_domain",
  "updated_at": "2026-12-01T17:00:00Z"
}
```

### Update Bundle Domain

**POST** `/v1/organizations/claude_tag/bundles/{bundle_id}/domains/{domain_id}`

Change a Bundle Domain. It keeps its identifier. A field left out is unchanged, also inside `match`. A change of `action` must also send `ports`, `methods`, and `path_patterns`.

#### Path parameters

- `bundle_id: string`

  The Bundle's identifier, starting with `capp_`.

- `domain_id: string`

  The Bundle Domain's identifier, starting with `apr_`.

#### Headers

- `"anthropic-version": optional string`

  The version of the Claude API you want to use.

  Read more about versioning and our version history [here](https://platform.claude.com/docs/en/api/versioning?sdk=http).

- `"anthropic-beta": optional array of AnthropicBeta`

  This endpoint is in beta: requests must send `experimental-claude-tag-2026-10-21` in this header.

  - `string`

  - `"computer-use-2024-10-22"`

  - `"computer-use-2025-01-24"`

  - `"output-128k-2025-02-19"`

  - `"mcp-client-2025-04-04"`

  - `"mcp-client-2025-11-20"`

  - `"dev-full-thinking-2025-05-14"`

  - `"interleaved-thinking-2025-05-14"`

  - `"code-execution-2025-05-22"`

  - `"context-1m-2025-08-07"`

  - `"context-management-2025-06-27"`

  - `"model-context-window-exceeded-2025-08-26"`

  - `"fast-mode-2026-02-01"`

  - `"output-300k-2026-03-24"`

  - `"user-profiles-2026-03-24"`

  - `"user-profiles-2026-08-18"`

  - `"user-profiles-2026-09-04"`

  - `"advisor-tool-2026-03-01"`

  - `"managed-agents-2026-04-01"`

  - `"dreaming-2026-04-21"`

  - `"thinking-token-count-2026-05-13"`

  - `"server-side-fallback-2026-06-01"`

  - `"server-side-fallback-2026-07-01"`

  - `"fallback-credit-2026-06-01"`

  - `"fallback-credit-2026-07-01"`

  - `"agent-memory-2026-07-22"`

  - `"mid-conversation-tool-changes-2026-07-01"`

  - `"compact-2026-01-12"`

  - `"computer-use-2025-11-24"`

  - `"mcp-tunnels-2026-06-22"`

  - `"structured-outputs-2025-11-13"`

  - `"task-budgets-2026-03-13"`

  - `"thinking-display-updates-2026-08-18"`

  - `"mid-conversation-output-config-2026-07-01"`

  - `"thinking-binding-controls-2026-08-01"`

  - `"mid-conversation-system-clear-at-2026-08-21"`

  - `"compact-2026-09-04"`

  - `"inline-tools-2026-09-15"`

  - `"mcp-client-2026-09-15"`

  - `"ce-plugins-2026-09-01"`

  - `"spend-limit-reads-2026-09-26"`

  - `"telemetry-destinations-2026-08-11"`

  - `"webhooks-2026-10-07"`

  - `"admin-user-sign-out-2026-10-08"`

  - `"message-threads-2026-08-12"`

  - `"analytics-usage-cost-2026-08-24"`

  - `"experimental-claude-tag-2026-10-21"`

  - `"admin-ip-allowlist-2026-10-22"`

  - `"ce-claude-code-managed-settings-2026-10-06"`

  - `"ce-connectors-2026-09-16"`

  - `"ce-project-tags-2026-10-09"`

  - `"efs-2026-10-01"`

  - `"google-managed-data-controls-2026-09-01"`

  - `"mcp-client-2026-11-21"`

  - `"platform-efs-attestation-2026-11-05"`

  - `"resumption-2026-10-08"`

  - `"thinking-display-titles-2026-12-01"`

  - `"user-profiles-billing-2026-10-01"`

#### Body parameters

- `action: optional BetaClaudeTagBundleDomainAction`

  What happens to those requests.

  - `BetaClaudeTagBundleDomainAllow object`

    Let the requests through.

    - `type: "allow"`

  - `BetaClaudeTagBundleDomainBlock object`

    Refuse the requests.

    - `type: "block"`

- `match: optional BetaClaudeTagBundleDomainMatchUpdate`

  The requests to cover.

  - `hosts: optional array of string`

    The hosts, as the whole list. An entry is a hostname, or `*.` followed by a domain. `*.example.com` does not cover `example.com` itself. To allow every host, send `["*"]`. You cannot use `*` in a block or with other hosts.

  - `methods: optional array of BetaClaudeTagBundleDomainMethod or null`

    The HTTP methods, as the whole list. Null covers every method, including `POST` and `DELETE`.

    - `"GET"`

    - `"HEAD"`

    - `"POST"`

    - `"PUT"`

    - `"PATCH"`

    - `"DELETE"`

    - `"OPTIONS"`

  - `path_patterns: optional array of string or null`

    RE2 regular expressions for the paths, as the whole list. A pattern can match anywhere in the path. Null covers every path.

  - `ports: optional array of number or null`

    The port numbers, as the whole list. Null covers every port. It cannot be null for an allow.

#### Returns

- `BetaClaudeTagBundleDomain object`

  A network rule of a Bundle. It allows or blocks requests in the sessions that can use the Bundle.

  - `type: "bundle_domain"`

  - `id: string`

    The Bundle Domain's identifier. Starts with `apr_`.

  - `action: BetaClaudeTagBundleDomainAction`

    What happens to those requests.

    - `BetaClaudeTagBundleDomainAllow object`

      Let the requests through.

      - `type: "allow"`

    - `BetaClaudeTagBundleDomainBlock object`

      Refuse the requests.

      - `type: "block"`

  - `bundle_id: string`

    The Bundle's identifier. Starts with `capp_`.

  - `created_at: string`

    Time the Bundle Domain was created.

    format: date-time

  - `match: BetaClaudeTagBundleDomainMatch`

    The requests it covers.

    - `condition: string or null`

      A CEL expression that the requests also fit. Null when there is none. This API cannot set it.

    - `hosts: array of string`

      The hosts. An entry is a hostname, or `*.` followed by a domain, which covers the hosts under that domain and not the domain itself. `["*"]` covers every host. Never empty.

    - `methods: array of BetaClaudeTagBundleDomainMethod or null`

      The HTTP methods. Null for every method.

      - `"GET"`

      - `"HEAD"`

      - `"POST"`

      - `"PUT"`

      - `"PATCH"`

      - `"DELETE"`

      - `"OPTIONS"`

    - `path_patterns: array of string or null`

      RE2 regular expressions for the paths. Null for every path.

    - `ports: array of number or null`

      The ports. Null for every port.

  - `read_only: boolean`

    True when this API cannot update or delete the Bundle Domain.

  - `updated_at: string`

    Time of the last change to the Bundle Domain.

    format: date-time

#### Errors

Any method can also return the general [HTTP errors](https://platform.claude.com/docs/en/api/errors?sdk=http).

Each code below is the value of `error.details.error_code` in the response body.

- `bundle_attachment_not_supported` (HTTP status 400)

  The Bundle has an attachment this API does not support editing, so the Bundle can be changed only in claude.ai.

- `bundle_on_call` (HTTP status 400)

  This Bundle is managed in claude.ai and can't be changed through the API.

- `cmek_not_ruled_out` (HTTP status 400)

  The request is not supported for an organization that may use customer-managed encryption keys.

- `cmek_operation_unsupported` (HTTP status 400)

  The request is not supported for an organization that uses customer-managed encryption keys.

- `credential_host_restricted` (HTTP status 400)

  The organization has a network rule that blocks requests to a host in the request or requires approval for them.

- `domain_limit_exceeded` (HTTP status 400)

  The Bundle holds as many Bundle Domains as it can. Only a create returns this.

- `domain_read_only` (HTTP status 400)

  The Bundle Domain is read-only.

- `api_key_scope_missing` (HTTP status 403)

  The API key lacks the scope the request needs: `read:claude_tag` for a read, `write:claude_tag` for a change.

- `claude_tag_writes_not_enabled` (HTTP status 403)

  Changes through the Claude Tag API are not enabled for the organization.

- `compliance_configuration_restricted` (HTTP status 403)

  The organization's compliance configuration does not let Claude Tag store anything new.

- `organization_level_scoped_api_key_required` (HTTP status 403)

  The credential is not a scoped API key that is bound at the organization level.

- `remote_sessions_not_enabled` (HTTP status 403)

  Remote sessions are not enabled for the organization.

- `domain_already_exists` (HTTP status 409)

  Another Bundle Domain of the Bundle has the same `match` and `action`.

- `slack_channel_set_up_settings_conflict` (HTTP status 409)

  The request set the channel up, and something else then changed the channel or removed it. Nothing of `settings` was stored.

#### Example

```bash
curl https://api.anthropic.com/v1/organizations/claude_tag/bundles/$BUNDLE_ID/domains/$DOMAIN_ID \
    -H 'Content-Type: application/json' \
    -H 'anthropic-version: 2026-10-21' \
    -H 'anthropic-beta: experimental-claude-tag-2026-10-21' \
    -H "Authorization: Bearer $ANTHROPIC_API_KEY" \
    -d '{
          "match": {
            "hosts": [
              "example.com",
              "*.example.com"
            ]
          }
        }'
```

##### Response (200)

```json
{
  "id": "apr_01SvpyRQK3nN6eH9uhRA7n1q",
  "action": {
    "type": "allow"
  },
  "bundle_id": "capp_011CZkZjLP1cWxj5EtMmdgbq",
  "created_at": "2026-12-01T17:00:00Z",
  "match": {
    "condition": null,
    "hosts": [
      "example.com"
    ],
    "methods": [
      "GET",
      "HEAD",
      "OPTIONS"
    ],
    "path_patterns": [
      "^/docs(/|$)"
    ],
    "ports": [
      443
    ]
  },
  "read_only": false,
  "type": "bundle_domain",
  "updated_at": "2026-12-01T17:00:00Z"
}
```

### Delete Bundle Domain

**DELETE** `/v1/organizations/claude_tag/bundles/{bundle_id}/domains/{domain_id}`

Delete a Bundle Domain. Requests that it allowed or blocked are then decided by what else covers them.

#### Path parameters

- `bundle_id: string`

  The Bundle's identifier, starting with `capp_`.

- `domain_id: string`

  The Bundle Domain's identifier, starting with `apr_`.

#### Headers

- `"anthropic-version": optional string`

  The version of the Claude API you want to use.

  Read more about versioning and our version history [here](https://platform.claude.com/docs/en/api/versioning?sdk=http).

- `"anthropic-beta": optional array of AnthropicBeta`

  This endpoint is in beta: requests must send `experimental-claude-tag-2026-10-21` in this header.

  - `string`

  - `"computer-use-2024-10-22"`

  - `"computer-use-2025-01-24"`

  - `"output-128k-2025-02-19"`

  - `"mcp-client-2025-04-04"`

  - `"mcp-client-2025-11-20"`

  - `"dev-full-thinking-2025-05-14"`

  - `"interleaved-thinking-2025-05-14"`

  - `"code-execution-2025-05-22"`

  - `"context-1m-2025-08-07"`

  - `"context-management-2025-06-27"`

  - `"model-context-window-exceeded-2025-08-26"`

  - `"fast-mode-2026-02-01"`

  - `"output-300k-2026-03-24"`

  - `"user-profiles-2026-03-24"`

  - `"user-profiles-2026-08-18"`

  - `"user-profiles-2026-09-04"`

  - `"advisor-tool-2026-03-01"`

  - `"managed-agents-2026-04-01"`

  - `"dreaming-2026-04-21"`

  - `"thinking-token-count-2026-05-13"`

  - `"server-side-fallback-2026-06-01"`

  - `"server-side-fallback-2026-07-01"`

  - `"fallback-credit-2026-06-01"`

  - `"fallback-credit-2026-07-01"`

  - `"agent-memory-2026-07-22"`

  - `"mid-conversation-tool-changes-2026-07-01"`

  - `"compact-2026-01-12"`

  - `"computer-use-2025-11-24"`

  - `"mcp-tunnels-2026-06-22"`

  - `"structured-outputs-2025-11-13"`

  - `"task-budgets-2026-03-13"`

  - `"thinking-display-updates-2026-08-18"`

  - `"mid-conversation-output-config-2026-07-01"`

  - `"thinking-binding-controls-2026-08-01"`

  - `"mid-conversation-system-clear-at-2026-08-21"`

  - `"compact-2026-09-04"`

  - `"inline-tools-2026-09-15"`

  - `"mcp-client-2026-09-15"`

  - `"ce-plugins-2026-09-01"`

  - `"spend-limit-reads-2026-09-26"`

  - `"telemetry-destinations-2026-08-11"`

  - `"webhooks-2026-10-07"`

  - `"admin-user-sign-out-2026-10-08"`

  - `"message-threads-2026-08-12"`

  - `"analytics-usage-cost-2026-08-24"`

  - `"experimental-claude-tag-2026-10-21"`

  - `"admin-ip-allowlist-2026-10-22"`

  - `"ce-claude-code-managed-settings-2026-10-06"`

  - `"ce-connectors-2026-09-16"`

  - `"ce-project-tags-2026-10-09"`

  - `"efs-2026-10-01"`

  - `"google-managed-data-controls-2026-09-01"`

  - `"mcp-client-2026-11-21"`

  - `"platform-efs-attestation-2026-11-05"`

  - `"resumption-2026-10-08"`

  - `"thinking-display-titles-2026-12-01"`

  - `"user-profiles-billing-2026-10-01"`

#### Returns

- `BetaClaudeTagDeletedBundleDomain object`

  Confirms that a Bundle Domain was deleted.

  - `type: "bundle_domain_deleted"`

  - `bundle_domain_id: string`

    The identifier the Bundle Domain had.

#### Errors

Any method can also return the general [HTTP errors](https://platform.claude.com/docs/en/api/errors?sdk=http).

Each code below is the value of `error.details.error_code` in the response body.

- `bundle_attachment_not_supported` (HTTP status 400)

  The Bundle has an attachment this API does not support editing, so the Bundle can be changed only in claude.ai.

- `bundle_on_call` (HTTP status 400)

  This Bundle is managed in claude.ai and can't be changed through the API.

- `domain_read_only` (HTTP status 400)

  The Bundle Domain is read-only.

- `api_key_scope_missing` (HTTP status 403)

  The API key lacks the scope the request needs: `read:claude_tag` for a read, `write:claude_tag` for a change.

- `claude_tag_writes_not_enabled` (HTTP status 403)

  Changes through the Claude Tag API are not enabled for the organization.

- `compliance_configuration_restricted` (HTTP status 403)

  The organization's compliance configuration does not let Claude Tag store anything new.

- `organization_level_scoped_api_key_required` (HTTP status 403)

  The credential is not a scoped API key that is bound at the organization level.

- `slack_channel_set_up_settings_conflict` (HTTP status 409)

  The request set the channel up, and something else then changed the channel or removed it. Nothing of `settings` was stored.

#### Example

```bash
curl https://api.anthropic.com/v1/organizations/claude_tag/bundles/$BUNDLE_ID/domains/$DOMAIN_ID \
    -X DELETE \
    -H 'anthropic-version: 2026-10-21' \
    -H 'anthropic-beta: experimental-claude-tag-2026-10-21' \
    -H "Authorization: Bearer $ANTHROPIC_API_KEY"
```

##### Response (200)

```json
{
  "bundle_domain_id": "bundle_domain_id",
  "type": "bundle_domain_deleted"
}
```

## Bundles › Targets

### List Bundle Targets

**GET** `/v1/organizations/claude_tag/bundles/{bundle_id}/targets`

List the Slack channels and Slack workspaces a Bundle is attached to, newest first by `created_at`. Only channels and workspaces the organization owns are listed; a Bundle that is attached to anything else has no Bundle Target for it.

#### Path parameters

- `bundle_id: string`

  The Bundle's identifier, starting with `capp_`.

#### Query parameters

- `limit: optional number`

  Number of items to return per page, between 1 and 100. Defaults to 20.

  format: int32, maximum: 100

- `page: optional string`

  Opaque cursor from a previous response's `next_page`.

#### Headers

- `"anthropic-version": optional string`

  The version of the Claude API you want to use.

  Read more about versioning and our version history [here](https://platform.claude.com/docs/en/api/versioning?sdk=http).

- `"anthropic-beta": optional array of AnthropicBeta`

  This endpoint is in beta: requests must send `experimental-claude-tag-2026-10-21` in this header.

  - `string`

  - `"computer-use-2024-10-22"`

  - `"computer-use-2025-01-24"`

  - `"output-128k-2025-02-19"`

  - `"mcp-client-2025-04-04"`

  - `"mcp-client-2025-11-20"`

  - `"dev-full-thinking-2025-05-14"`

  - `"interleaved-thinking-2025-05-14"`

  - `"code-execution-2025-05-22"`

  - `"context-1m-2025-08-07"`

  - `"context-management-2025-06-27"`

  - `"model-context-window-exceeded-2025-08-26"`

  - `"fast-mode-2026-02-01"`

  - `"output-300k-2026-03-24"`

  - `"user-profiles-2026-03-24"`

  - `"user-profiles-2026-08-18"`

  - `"user-profiles-2026-09-04"`

  - `"advisor-tool-2026-03-01"`

  - `"managed-agents-2026-04-01"`

  - `"dreaming-2026-04-21"`

  - `"thinking-token-count-2026-05-13"`

  - `"server-side-fallback-2026-06-01"`

  - `"server-side-fallback-2026-07-01"`

  - `"fallback-credit-2026-06-01"`

  - `"fallback-credit-2026-07-01"`

  - `"agent-memory-2026-07-22"`

  - `"mid-conversation-tool-changes-2026-07-01"`

  - `"compact-2026-01-12"`

  - `"computer-use-2025-11-24"`

  - `"mcp-tunnels-2026-06-22"`

  - `"structured-outputs-2025-11-13"`

  - `"task-budgets-2026-03-13"`

  - `"thinking-display-updates-2026-08-18"`

  - `"mid-conversation-output-config-2026-07-01"`

  - `"thinking-binding-controls-2026-08-01"`

  - `"mid-conversation-system-clear-at-2026-08-21"`

  - `"compact-2026-09-04"`

  - `"inline-tools-2026-09-15"`

  - `"mcp-client-2026-09-15"`

  - `"ce-plugins-2026-09-01"`

  - `"spend-limit-reads-2026-09-26"`

  - `"telemetry-destinations-2026-08-11"`

  - `"webhooks-2026-10-07"`

  - `"admin-user-sign-out-2026-10-08"`

  - `"message-threads-2026-08-12"`

  - `"analytics-usage-cost-2026-08-24"`

  - `"experimental-claude-tag-2026-10-21"`

  - `"admin-ip-allowlist-2026-10-22"`

  - `"ce-claude-code-managed-settings-2026-10-06"`

  - `"ce-connectors-2026-09-16"`

  - `"ce-project-tags-2026-10-09"`

  - `"efs-2026-10-01"`

  - `"google-managed-data-controls-2026-09-01"`

  - `"mcp-client-2026-11-21"`

  - `"platform-efs-attestation-2026-11-05"`

  - `"resumption-2026-10-08"`

  - `"thinking-display-titles-2026-12-01"`

  - `"user-profiles-billing-2026-10-01"`

#### Returns

- `data: array of BetaClaudeTagBundleTarget`

  Bundle Targets on this page, newest first.

  - `BetaClaudeTagSlackChannelBundleTarget object`

    One Bundle attached to one Slack channel. The Bundle can be used in that channel only.

    - `type: "slack_channel"`

    - `id: string`

      The Bundle Target's identifier. Starts with `btgt_`. No two Bundle Targets have the same one, and the same Bundle and target always give the same one, also after a detach and a new attach. It is opaque.

    - `created_at: string`

      Time the Bundle was attached.

      format: date-time

    - `slack_channel_id: string`

      The identifier of the Slack channel the Bundle is attached to, starting with `slch_`. It is the channel object's `id`, not Slack's `channel_id`.

  - `BetaClaudeTagSlackWorkspaceBundleTarget object`

    One Bundle attached to one Slack workspace. The Bundle can be used in the workspace and in every channel in it.

    - `type: "slack_workspace"`

    - `id: string`

      The Bundle Target's identifier. Starts with `btgt_`. No two Bundle Targets have the same one, and the same Bundle and target always give the same one, also after a detach and a new attach. It is opaque.

    - `created_at: string`

      Time the Bundle was attached.

      format: date-time

    - `slack_workspace_id: string`

      The identifier of the Slack workspace the Bundle is attached to, starting with `slws_`.

- `next_page: string or null`

  Cursor for the next page. Null on the last page.

#### Errors

Any method can also return the general [HTTP errors](https://platform.claude.com/docs/en/api/errors?sdk=http).

Each code below is the value of `error.details.error_code` in the response body.

- `api_key_scope_missing` (HTTP status 403)

  The API key lacks the scope the request needs: `read:claude_tag` for a read, `write:claude_tag` for a change.

- `claude_tag_writes_not_enabled` (HTTP status 403)

  Changes through the Claude Tag API are not enabled for the organization.

- `compliance_configuration_restricted` (HTTP status 403)

  The organization's compliance configuration does not let Claude Tag store anything new.

- `organization_level_scoped_api_key_required` (HTTP status 403)

  The credential is not a scoped API key that is bound at the organization level.

#### Example

```bash
curl https://api.anthropic.com/v1/organizations/claude_tag/bundles/$BUNDLE_ID/targets \
    -H 'anthropic-version: 2026-10-21' \
    -H 'anthropic-beta: experimental-claude-tag-2026-10-21' \
    -H "Authorization: Bearer $ANTHROPIC_API_KEY"
```

##### Response (200)

```json
{
  "data": [
    {
      "id": "id",
      "created_at": "2019-12-27T18:11:19.117Z",
      "slack_channel_id": "slack_channel_id",
      "type": "slack_channel"
    }
  ],
  "next_page": "next_page"
}
```

### Attach Bundle

**POST** `/v1/organizations/claude_tag/bundles/{bundle_id}/targets`

Attach a Bundle to a Slack channel or a Slack workspace. A Bundle attached to a workspace can be used in the workspace and in every channel in it. Attaching a Bundle to a channel or workspace it is already attached to returns the existing Bundle Target. The channel or workspace must be set up: attaching never sets a channel up. A group direct message takes no Bundle and returns 400.

#### Path parameters

- `bundle_id: string`

  The Bundle's identifier, starting with `capp_`.

#### Headers

- `"anthropic-version": optional string`

  The version of the Claude API you want to use.

  Read more about versioning and our version history [here](https://platform.claude.com/docs/en/api/versioning?sdk=http).

- `"anthropic-beta": optional array of AnthropicBeta`

  This endpoint is in beta: requests must send `experimental-claude-tag-2026-10-21` in this header.

  - `string`

  - `"computer-use-2024-10-22"`

  - `"computer-use-2025-01-24"`

  - `"output-128k-2025-02-19"`

  - `"mcp-client-2025-04-04"`

  - `"mcp-client-2025-11-20"`

  - `"dev-full-thinking-2025-05-14"`

  - `"interleaved-thinking-2025-05-14"`

  - `"code-execution-2025-05-22"`

  - `"context-1m-2025-08-07"`

  - `"context-management-2025-06-27"`

  - `"model-context-window-exceeded-2025-08-26"`

  - `"fast-mode-2026-02-01"`

  - `"output-300k-2026-03-24"`

  - `"user-profiles-2026-03-24"`

  - `"user-profiles-2026-08-18"`

  - `"user-profiles-2026-09-04"`

  - `"advisor-tool-2026-03-01"`

  - `"managed-agents-2026-04-01"`

  - `"dreaming-2026-04-21"`

  - `"thinking-token-count-2026-05-13"`

  - `"server-side-fallback-2026-06-01"`

  - `"server-side-fallback-2026-07-01"`

  - `"fallback-credit-2026-06-01"`

  - `"fallback-credit-2026-07-01"`

  - `"agent-memory-2026-07-22"`

  - `"mid-conversation-tool-changes-2026-07-01"`

  - `"compact-2026-01-12"`

  - `"computer-use-2025-11-24"`

  - `"mcp-tunnels-2026-06-22"`

  - `"structured-outputs-2025-11-13"`

  - `"task-budgets-2026-03-13"`

  - `"thinking-display-updates-2026-08-18"`

  - `"mid-conversation-output-config-2026-07-01"`

  - `"thinking-binding-controls-2026-08-01"`

  - `"mid-conversation-system-clear-at-2026-08-21"`

  - `"compact-2026-09-04"`

  - `"inline-tools-2026-09-15"`

  - `"mcp-client-2026-09-15"`

  - `"ce-plugins-2026-09-01"`

  - `"spend-limit-reads-2026-09-26"`

  - `"telemetry-destinations-2026-08-11"`

  - `"webhooks-2026-10-07"`

  - `"admin-user-sign-out-2026-10-08"`

  - `"message-threads-2026-08-12"`

  - `"analytics-usage-cost-2026-08-24"`

  - `"experimental-claude-tag-2026-10-21"`

  - `"admin-ip-allowlist-2026-10-22"`

  - `"ce-claude-code-managed-settings-2026-10-06"`

  - `"ce-connectors-2026-09-16"`

  - `"ce-project-tags-2026-10-09"`

  - `"efs-2026-10-01"`

  - `"google-managed-data-controls-2026-09-01"`

  - `"mcp-client-2026-11-21"`

  - `"platform-efs-attestation-2026-11-05"`

  - `"resumption-2026-10-08"`

  - `"thinking-display-titles-2026-12-01"`

  - `"user-profiles-billing-2026-10-01"`

#### Body parameters

- `target: BetaClaudeTagBundleTargetCreate`

  - `BetaClaudeTagSlackChannelBundleTargetCreate object`

    Attach the Bundle to a Slack channel.

    - `type: "slack_channel"`

    - `slack_channel_id: string`

      The identifier of the Slack channel to attach the Bundle to, starting with `slch_`. It is the channel object's `id`, not Slack's `channel_id`.

      minLength: 8, maxLength: 64

  - `BetaClaudeTagSlackWorkspaceBundleTargetCreate object`

    Attach the Bundle to a Slack workspace.

    - `type: "slack_workspace"`

    - `slack_workspace_id: string`

      The identifier of the Slack workspace to attach the Bundle to, starting with `slws_`.

      minLength: 8, maxLength: 64

#### Returns

- `BetaClaudeTagBundleTarget = BetaClaudeTagSlackChannelBundleTarget or BetaClaudeTagSlackWorkspaceBundleTarget`

  One Bundle attached to one Slack channel or one Slack workspace. More types of target can be added.

  - `BetaClaudeTagSlackChannelBundleTarget object`

    One Bundle attached to one Slack channel. The Bundle can be used in that channel only.

    - `type: "slack_channel"`

    - `id: string`

      The Bundle Target's identifier. Starts with `btgt_`. No two Bundle Targets have the same one, and the same Bundle and target always give the same one, also after a detach and a new attach. It is opaque.

    - `created_at: string`

      Time the Bundle was attached.

      format: date-time

    - `slack_channel_id: string`

      The identifier of the Slack channel the Bundle is attached to, starting with `slch_`. It is the channel object's `id`, not Slack's `channel_id`.

  - `BetaClaudeTagSlackWorkspaceBundleTarget object`

    One Bundle attached to one Slack workspace. The Bundle can be used in the workspace and in every channel in it.

    - `type: "slack_workspace"`

    - `id: string`

      The Bundle Target's identifier. Starts with `btgt_`. No two Bundle Targets have the same one, and the same Bundle and target always give the same one, also after a detach and a new attach. It is opaque.

    - `created_at: string`

      Time the Bundle was attached.

      format: date-time

    - `slack_workspace_id: string`

      The identifier of the Slack workspace the Bundle is attached to, starting with `slws_`.

#### Errors

Any method can also return the general [HTTP errors](https://platform.claude.com/docs/en/api/errors?sdk=http).

Each code below is the value of `error.details.error_code` in the response body.

- `api_key_scope_missing` (HTTP status 403)

  The API key lacks the scope the request needs: `read:claude_tag` for a read, `write:claude_tag` for a change.

- `claude_tag_writes_not_enabled` (HTTP status 403)

  Changes through the Claude Tag API are not enabled for the organization.

- `compliance_configuration_restricted` (HTTP status 403)

  The organization's compliance configuration does not let Claude Tag store anything new.

- `organization_level_scoped_api_key_required` (HTTP status 403)

  The credential is not a scoped API key that is bound at the organization level.

#### Example

```bash
curl https://api.anthropic.com/v1/organizations/claude_tag/bundles/$BUNDLE_ID/targets \
    -H 'Content-Type: application/json' \
    -H 'anthropic-version: 2026-10-21' \
    -H 'anthropic-beta: experimental-claude-tag-2026-10-21' \
    -H "Authorization: Bearer $ANTHROPIC_API_KEY" \
    -d '{
          "slack_channel_id": "slch_01SvpyRQK3nN6eH9uhRA7n1q",
          "type": "slack_channel"
        }'
```

##### Response (200)

```json
{
  "id": "id",
  "created_at": "2019-12-27T18:11:19.117Z",
  "slack_channel_id": "slack_channel_id",
  "type": "slack_channel"
}
```

### Get Bundle Target

**GET** `/v1/organizations/claude_tag/bundles/{bundle_id}/targets/{target_id}`

Get one Bundle Target. Returns 404 when `target_id` is the identifier of another Bundle's Bundle Target, or the Bundle Target was detached.

#### Path parameters

- `bundle_id: string`

  The Bundle's identifier, starting with `capp_`.

- `target_id: string`

  The Bundle Target's identifier, starting with `btgt_`. Attach Bundle and List Bundle Targets return it. It is never the identifier of the channel or workspace.

#### Headers

- `"anthropic-version": optional string`

  The version of the Claude API you want to use.

  Read more about versioning and our version history [here](https://platform.claude.com/docs/en/api/versioning?sdk=http).

- `"anthropic-beta": optional array of AnthropicBeta`

  This endpoint is in beta: requests must send `experimental-claude-tag-2026-10-21` in this header.

  - `string`

  - `"computer-use-2024-10-22"`

  - `"computer-use-2025-01-24"`

  - `"output-128k-2025-02-19"`

  - `"mcp-client-2025-04-04"`

  - `"mcp-client-2025-11-20"`

  - `"dev-full-thinking-2025-05-14"`

  - `"interleaved-thinking-2025-05-14"`

  - `"code-execution-2025-05-22"`

  - `"context-1m-2025-08-07"`

  - `"context-management-2025-06-27"`

  - `"model-context-window-exceeded-2025-08-26"`

  - `"fast-mode-2026-02-01"`

  - `"output-300k-2026-03-24"`

  - `"user-profiles-2026-03-24"`

  - `"user-profiles-2026-08-18"`

  - `"user-profiles-2026-09-04"`

  - `"advisor-tool-2026-03-01"`

  - `"managed-agents-2026-04-01"`

  - `"dreaming-2026-04-21"`

  - `"thinking-token-count-2026-05-13"`

  - `"server-side-fallback-2026-06-01"`

  - `"server-side-fallback-2026-07-01"`

  - `"fallback-credit-2026-06-01"`

  - `"fallback-credit-2026-07-01"`

  - `"agent-memory-2026-07-22"`

  - `"mid-conversation-tool-changes-2026-07-01"`

  - `"compact-2026-01-12"`

  - `"computer-use-2025-11-24"`

  - `"mcp-tunnels-2026-06-22"`

  - `"structured-outputs-2025-11-13"`

  - `"task-budgets-2026-03-13"`

  - `"thinking-display-updates-2026-08-18"`

  - `"mid-conversation-output-config-2026-07-01"`

  - `"thinking-binding-controls-2026-08-01"`

  - `"mid-conversation-system-clear-at-2026-08-21"`

  - `"compact-2026-09-04"`

  - `"inline-tools-2026-09-15"`

  - `"mcp-client-2026-09-15"`

  - `"ce-plugins-2026-09-01"`

  - `"spend-limit-reads-2026-09-26"`

  - `"telemetry-destinations-2026-08-11"`

  - `"webhooks-2026-10-07"`

  - `"admin-user-sign-out-2026-10-08"`

  - `"message-threads-2026-08-12"`

  - `"analytics-usage-cost-2026-08-24"`

  - `"experimental-claude-tag-2026-10-21"`

  - `"admin-ip-allowlist-2026-10-22"`

  - `"ce-claude-code-managed-settings-2026-10-06"`

  - `"ce-connectors-2026-09-16"`

  - `"ce-project-tags-2026-10-09"`

  - `"efs-2026-10-01"`

  - `"google-managed-data-controls-2026-09-01"`

  - `"mcp-client-2026-11-21"`

  - `"platform-efs-attestation-2026-11-05"`

  - `"resumption-2026-10-08"`

  - `"thinking-display-titles-2026-12-01"`

  - `"user-profiles-billing-2026-10-01"`

#### Returns

- `BetaClaudeTagBundleTarget = BetaClaudeTagSlackChannelBundleTarget or BetaClaudeTagSlackWorkspaceBundleTarget`

  One Bundle attached to one Slack channel or one Slack workspace. More types of target can be added.

  - `BetaClaudeTagSlackChannelBundleTarget object`

    One Bundle attached to one Slack channel. The Bundle can be used in that channel only.

    - `type: "slack_channel"`

    - `id: string`

      The Bundle Target's identifier. Starts with `btgt_`. No two Bundle Targets have the same one, and the same Bundle and target always give the same one, also after a detach and a new attach. It is opaque.

    - `created_at: string`

      Time the Bundle was attached.

      format: date-time

    - `slack_channel_id: string`

      The identifier of the Slack channel the Bundle is attached to, starting with `slch_`. It is the channel object's `id`, not Slack's `channel_id`.

  - `BetaClaudeTagSlackWorkspaceBundleTarget object`

    One Bundle attached to one Slack workspace. The Bundle can be used in the workspace and in every channel in it.

    - `type: "slack_workspace"`

    - `id: string`

      The Bundle Target's identifier. Starts with `btgt_`. No two Bundle Targets have the same one, and the same Bundle and target always give the same one, also after a detach and a new attach. It is opaque.

    - `created_at: string`

      Time the Bundle was attached.

      format: date-time

    - `slack_workspace_id: string`

      The identifier of the Slack workspace the Bundle is attached to, starting with `slws_`.

#### Errors

Any method can also return the general [HTTP errors](https://platform.claude.com/docs/en/api/errors?sdk=http).

Each code below is the value of `error.details.error_code` in the response body.

- `api_key_scope_missing` (HTTP status 403)

  The API key lacks the scope the request needs: `read:claude_tag` for a read, `write:claude_tag` for a change.

- `claude_tag_writes_not_enabled` (HTTP status 403)

  Changes through the Claude Tag API are not enabled for the organization.

- `compliance_configuration_restricted` (HTTP status 403)

  The organization's compliance configuration does not let Claude Tag store anything new.

- `organization_level_scoped_api_key_required` (HTTP status 403)

  The credential is not a scoped API key that is bound at the organization level.

#### Example

```bash
curl https://api.anthropic.com/v1/organizations/claude_tag/bundles/$BUNDLE_ID/targets/$TARGET_ID \
    -H 'anthropic-version: 2026-10-21' \
    -H 'anthropic-beta: experimental-claude-tag-2026-10-21' \
    -H "Authorization: Bearer $ANTHROPIC_API_KEY"
```

##### Response (200)

```json
{
  "id": "id",
  "created_at": "2019-12-27T18:11:19.117Z",
  "slack_channel_id": "slack_channel_id",
  "type": "slack_channel"
}
```

### Detach Bundle

**DELETE** `/v1/organizations/claude_tag/bundles/{bundle_id}/targets/{target_id}`

Detach a Bundle from a Slack channel or a Slack workspace. A repeated detach returns 404.

#### Path parameters

- `bundle_id: string`

  The Bundle's identifier, starting with `capp_`.

- `target_id: string`

  The Bundle Target's identifier, starting with `btgt_`. Attach Bundle and List Bundle Targets return it. It is never the identifier of the channel or workspace.

#### Headers

- `"anthropic-version": optional string`

  The version of the Claude API you want to use.

  Read more about versioning and our version history [here](https://platform.claude.com/docs/en/api/versioning?sdk=http).

- `"anthropic-beta": optional array of AnthropicBeta`

  This endpoint is in beta: requests must send `experimental-claude-tag-2026-10-21` in this header.

  - `string`

  - `"computer-use-2024-10-22"`

  - `"computer-use-2025-01-24"`

  - `"output-128k-2025-02-19"`

  - `"mcp-client-2025-04-04"`

  - `"mcp-client-2025-11-20"`

  - `"dev-full-thinking-2025-05-14"`

  - `"interleaved-thinking-2025-05-14"`

  - `"code-execution-2025-05-22"`

  - `"context-1m-2025-08-07"`

  - `"context-management-2025-06-27"`

  - `"model-context-window-exceeded-2025-08-26"`

  - `"fast-mode-2026-02-01"`

  - `"output-300k-2026-03-24"`

  - `"user-profiles-2026-03-24"`

  - `"user-profiles-2026-08-18"`

  - `"user-profiles-2026-09-04"`

  - `"advisor-tool-2026-03-01"`

  - `"managed-agents-2026-04-01"`

  - `"dreaming-2026-04-21"`

  - `"thinking-token-count-2026-05-13"`

  - `"server-side-fallback-2026-06-01"`

  - `"server-side-fallback-2026-07-01"`

  - `"fallback-credit-2026-06-01"`

  - `"fallback-credit-2026-07-01"`

  - `"agent-memory-2026-07-22"`

  - `"mid-conversation-tool-changes-2026-07-01"`

  - `"compact-2026-01-12"`

  - `"computer-use-2025-11-24"`

  - `"mcp-tunnels-2026-06-22"`

  - `"structured-outputs-2025-11-13"`

  - `"task-budgets-2026-03-13"`

  - `"thinking-display-updates-2026-08-18"`

  - `"mid-conversation-output-config-2026-07-01"`

  - `"thinking-binding-controls-2026-08-01"`

  - `"mid-conversation-system-clear-at-2026-08-21"`

  - `"compact-2026-09-04"`

  - `"inline-tools-2026-09-15"`

  - `"mcp-client-2026-09-15"`

  - `"ce-plugins-2026-09-01"`

  - `"spend-limit-reads-2026-09-26"`

  - `"telemetry-destinations-2026-08-11"`

  - `"webhooks-2026-10-07"`

  - `"admin-user-sign-out-2026-10-08"`

  - `"message-threads-2026-08-12"`

  - `"analytics-usage-cost-2026-08-24"`

  - `"experimental-claude-tag-2026-10-21"`

  - `"admin-ip-allowlist-2026-10-22"`

  - `"ce-claude-code-managed-settings-2026-10-06"`

  - `"ce-connectors-2026-09-16"`

  - `"ce-project-tags-2026-10-09"`

  - `"efs-2026-10-01"`

  - `"google-managed-data-controls-2026-09-01"`

  - `"mcp-client-2026-11-21"`

  - `"platform-efs-attestation-2026-11-05"`

  - `"resumption-2026-10-08"`

  - `"thinking-display-titles-2026-12-01"`

  - `"user-profiles-billing-2026-10-01"`

#### Returns

- `BetaClaudeTagDeletedBundleTarget object`

  Confirms that a Bundle was detached.

  - `type: "bundle_target_deleted"`

  - `bundle_target_id: string`

    The identifier the Bundle Target had.

  - `id: string`

    **Deprecated**: Use `bundle_target_id` instead. It always has the same value as `id`.

    The identifier the Bundle Target had.

#### Errors

Any method can also return the general [HTTP errors](https://platform.claude.com/docs/en/api/errors?sdk=http).

Each code below is the value of `error.details.error_code` in the response body.

- `api_key_scope_missing` (HTTP status 403)

  The API key lacks the scope the request needs: `read:claude_tag` for a read, `write:claude_tag` for a change.

- `claude_tag_writes_not_enabled` (HTTP status 403)

  Changes through the Claude Tag API are not enabled for the organization.

- `compliance_configuration_restricted` (HTTP status 403)

  The organization's compliance configuration does not let Claude Tag store anything new.

- `organization_level_scoped_api_key_required` (HTTP status 403)

  The credential is not a scoped API key that is bound at the organization level.

#### Example

```bash
curl https://api.anthropic.com/v1/organizations/claude_tag/bundles/$BUNDLE_ID/targets/$TARGET_ID \
    -X DELETE \
    -H 'anthropic-version: 2026-10-21' \
    -H 'anthropic-beta: experimental-claude-tag-2026-10-21' \
    -H "Authorization: Bearer $ANTHROPIC_API_KEY"
```

##### Response (200)

```json
{
  "id": "id",
  "bundle_target_id": "bundle_target_id",
  "type": "bundle_target_deleted"
}
```