---
title: Cancel a Dream
url: https://platform.claude.com/docs/en/api/beta/dreams/cancel
---

# Cancel a Dream

**POST** `/v1/dreams/{dream_id}/cancel`

Stop a `pending` or `running` dream.

The response shows `status` as `canceled`, unless the dream reached `completed` or `failed` first. `usage` can keep changing after the response. Canceling a `canceled` dream returns it unchanged. Canceling a `completed` or `failed` dream returns a 400 error.

See the [Dreams guide](https://platform.claude.com/docs/en/managed-agents/dreams?sdk=http#cancel-a-dream) to learn more about canceling dreams.

## Path parameters

- `dream_id: string`

  The ID of the dream to cancel (`drm_...`).

## Headers

- `"anthropic-version": optional string`

  The version of the Claude API you want to use.

  Read more about versioning and our version history [here](https://platform.claude.com/docs/en/api/versioning?sdk=http).

- `"anthropic-beta": optional array of AnthropicBeta`

  This endpoint is in beta: requests must send `dreaming-2026-04-21` in this header.

  - `string`

  - `"computer-use-2024-10-22"`

  - `"computer-use-2025-01-24"`

  - `"output-128k-2025-02-19"`

  - `"mcp-client-2025-04-04"`

  - `"mcp-client-2025-11-20"`

  - `"dev-full-thinking-2025-05-14"`

  - `"interleaved-thinking-2025-05-14"`

  - `"code-execution-2025-05-22"`

  - `"context-1m-2025-08-07"`

  - `"context-management-2025-06-27"`

  - `"model-context-window-exceeded-2025-08-26"`

  - `"fast-mode-2026-02-01"`

  - `"output-300k-2026-03-24"`

  - `"user-profiles-2026-03-24"`

  - `"user-profiles-2026-08-18"`

  - `"user-profiles-2026-09-04"`

  - `"advisor-tool-2026-03-01"`

  - `"managed-agents-2026-04-01"`

  - `"dreaming-2026-04-21"`

  - `"thinking-token-count-2026-05-13"`

  - `"server-side-fallback-2026-06-01"`

  - `"server-side-fallback-2026-07-01"`

  - `"fallback-credit-2026-06-01"`

  - `"fallback-credit-2026-07-01"`

  - `"agent-memory-2026-07-22"`

  - `"mid-conversation-tool-changes-2026-07-01"`

  - `"compact-2026-01-12"`

  - `"computer-use-2025-11-24"`

  - `"mcp-tunnels-2026-06-22"`

  - `"structured-outputs-2025-11-13"`

  - `"task-budgets-2026-03-13"`

  - `"thinking-display-updates-2026-08-18"`

  - `"mid-conversation-output-config-2026-07-01"`

  - `"thinking-binding-controls-2026-08-01"`

  - `"mid-conversation-system-clear-at-2026-08-21"`

  - `"compact-2026-09-04"`

  - `"inline-tools-2026-09-15"`

  - `"mcp-client-2026-09-15"`

  - `"ce-plugins-2026-09-01"`

  - `"spend-limit-reads-2026-09-26"`

  - `"telemetry-destinations-2026-08-11"`

  - `"webhooks-2026-10-07"`

  - `"admin-user-sign-out-2026-10-08"`

  - `"message-threads-2026-08-12"`

  - `"analytics-usage-cost-2026-08-24"`

  - `"experimental-claude-tag-2026-10-21"`

  - `"admin-ip-allowlist-2026-10-22"`

  - `"ce-claude-code-managed-settings-2026-10-06"`

  - `"ce-connectors-2026-09-16"`

  - `"ce-project-tags-2026-10-09"`

  - `"efs-2026-10-01"`

  - `"google-managed-data-controls-2026-09-01"`

  - `"mcp-client-2026-11-21"`

  - `"platform-efs-attestation-2026-11-05"`

  - `"resumption-2026-10-08"`

  - `"thinking-display-titles-2026-12-01"`

  - `"user-profiles-billing-2026-10-01"`

- `"anthropic-workspace-id": optional string`

  Optional header to select the Workspace for this request. The value is a Workspace ID (for example, `wrkspc_011CZkZaBF1tNoB5wlCeusgy`).

  Only needed for credentials that can act on more than one Workspace. A credential that belongs to a specific Workspace may omit it; if sent, it must match that Workspace.

## Returns

- `BetaDream object`

  An asynchronous job that reads a memory store and past sessions, then writes a reorganized version of that memory store.

  By default the dream writes its result to a new memory store and doesn't change the input memory store. With `output_behavior` set to `update_existing`, it writes its result into the input memory store instead.

  The Dreams API is in research preview: the request and response shapes are volatile and may change without the deprecation period that applies to stable endpoints.

  See the [Dreams guide](https://platform.claude.com/docs/en/managed-agents/dreams?sdk=http#how-it-works) for what a dream reads and produces.

  - `type: "dream"`

  - `id: string`

    The unique ID of the dream (`drm_...`).

  - `archived_at: string or null`

    When the dream was archived, in RFC 3339, or `null` if it hasn't been archived.

    format: date-time

  - `created_at: string`

    When the dream was created, in RFC 3339.

    Lists of dreams are sorted by this time, newest first.

    format: date-time

  - `ended_at: string or null`

    When the dream reached `completed`, `failed`, or `canceled`, in RFC 3339, or `null` if it is still `pending` or `running`.

    format: date-time

  - `error: BetaDreamErrorObject or null`

    Why the dream failed, or `null` if `status` isn't `failed`.

    - `type: string`

      A code for why the dream failed, such as `timeout` or `internal_error`.

      The [Dreams guide](https://platform.claude.com/docs/en/managed-agents/dreams?sdk=http#errors) lists common error codes and when they occur.

    - `message: string`

      A human-readable explanation of why the dream failed.

  - `inputs: array of BetaDreamInput`

    The sources that the dream reads, from the request that created it.

    - `BetaDreamMemoryStoreInput object`

      The memory store that a dream reads, given as an entry in `inputs`.

      With `output_behavior` set to `update_existing`, the dream writes its result into this memory store. Otherwise the dream doesn't change it.

      - `type: "memory_store"`

      - `memory_store_id: string`

        The ID of the memory store for the dream to read (`memstore_...`).

        The memory store must be in the same workspace as the dream and must not be archived.

        minLength: 1

    - `BetaDreamSessionsInput object`

      The sessions that a dream reads, given as an entry in `inputs`.

      - `type: "sessions"`

      - `session_ids: array of string`

        The IDs of the sessions whose transcripts the dream reads (`sesn_...`).

        Give 1 to 100 IDs, with no duplicates. Each session must be in the same workspace as the dream. Responses list the IDs in sorted order.

  - `instructions: string or null`

    The guidance given when the dream was created, or `null` if none was given.

  - `model: BetaDreamModelConfig`

    The model that runs a dream, from the request that created it.

    The dream uses this model for all of its work. The response always gives the model as an object, even if the request gave only a model ID.

    - `id: string`

      The ID of the model that runs the dream, as given in the request that created it.

      minLength: 1, maxLength: 256

    - `speed: optional "standard" or "fast"`

      How fast the model generates output for the dream. Always `standard`.

      - `"standard"`

      - `"fast"`

  - `output_behavior: BetaOutputBehavior`

    Where the dream writes its result, as set in the request that created the dream. If that request left out `output_behavior`, the dream used the `create_new` behavior.

    - `BetaOutputBehaviorCreateNew object`

      Write the result to a new memory store that starts as a copy of the input memory store. This is the default.

      The new memory store is in the same workspace as the dream. The dream doesn't change the input memory store.

      - `type: "create_new"`

    - `BetaOutputBehaviorUpdateExisting object`

      Write the result into the input memory store instead of a new memory store.

      The credential must be allowed to write memory stores, or the request returns a 403 error. While another `update_existing` dream on the same memory store hasn't fully stopped, the request returns a 409 error.

      - `type: "update_existing"`

      - `memory_store_id: string`

        The ID of the memory store for the dream to write its result to (`memstore_...`). It must be the memory store in the `memory_store` entry of `inputs`.

        minLength: 1

  - `outputs: array of BetaDreamOutput`

    The memory store that holds the dream's result, as a one-item array, or an empty array until the dream records that memory store.

    The array is empty while the dream is `pending` and for a short time after it starts `running`. It can stay empty if the dream fails or is canceled before then. The memory store holds the complete result only once `status` is `completed`.

    See the [Dreams guide](https://platform.claude.com/docs/en/managed-agents/dreams?sdk=http#use-the-output) for how to review and use the result.

    - `type: "memory_store"`

    - `memory_store_id: string`

      The ID of the memory store that the dream writes its result to (`memstore_...`).

      With `output_behavior` set to `create_new`, this is a new memory store. With `update_existing`, it is the input memory store.

  - `session_id: string or null`

    The ID of the session that runs the dream (`sesn_...`), or `null` if that session hasn't started.

    Stream that session's events to follow what the dream reads and writes.

    See the [Dreams guide](https://platform.claude.com/docs/en/managed-agents/dreams?sdk=http#watch-the-pipeline-run) for how to watch a running dream.

  - `status: BetaDreamStatus`

    Where a dream is in its lifecycle.

    `completed`, `failed`, and `canceled` are final: once a dream has one of these statuses, its status doesn't change again.

    See the [Dreams guide](https://platform.claude.com/docs/en/managed-agents/dreams?sdk=http#lifecycle) for what each status means.

    - `"pending"`

      The dream is waiting to start and hasn't read its inputs yet.

      `outputs` is empty and every `usage` count is zero.

    - `"running"`

      The dream is reading its inputs and writing its result.

      `usage` updates while the dream has this status.

    - `"completed"`

      The dream finished and its output memory store holds the complete result.

    - `"failed"`

      The dream stopped with an error, which `error` describes.

      If `outputs` references a memory store, that memory store keeps what the dream wrote before it stopped.

    - `"canceled"`

      A cancel request stopped the dream before it reached `completed` or `failed`.

      If `outputs` references a memory store, that memory store keeps what the dream wrote. `usage` can keep changing after the cancel.

  - `usage: BetaDreamUsage`

    The dream's token counts, which stop changing once its `status` is `completed` or `failed`. After a cancel, they can keep changing.

    - `cache_creation_input_tokens: number`

      The dream's input tokens that were written to the prompt cache, for both the 5-minute and 1-hour cache durations.

      format: int32

    - `cache_read_input_tokens: number`

      The dream's input tokens that were read from the prompt cache.

      format: int32

    - `input_tokens: number`

      The dream's input tokens that weren't read from or written to the prompt cache.

      format: int32

    - `output_tokens: number`

      The tokens that the model generated for the dream.

      format: int32

## Example

```bash
curl https://api.anthropic.com/v1/dreams/$DREAM_ID/cancel \
    -X POST \
    -H 'Content-Length: 0' \
    -H 'anthropic-version: 2026-10-21' \
    -H 'anthropic-beta: dreaming-2026-04-21' \
    -H "Authorization: Bearer $ANTHROPIC_API_KEY"
```

### Response (200)

```json
{
  "id": "id",
  "archived_at": "2019-12-27T18:11:19.117Z",
  "created_at": "2019-12-27T18:11:19.117Z",
  "ended_at": "2019-12-27T18:11:19.117Z",
  "error": {
    "message": "message",
    "type": "type"
  },
  "inputs": [
    {
      "memory_store_id": "x",
      "type": "memory_store"
    }
  ],
  "instructions": "instructions",
  "model": {
    "id": "x",
    "speed": "standard"
  },
  "output_behavior": {
    "type": "create_new"
  },
  "outputs": [
    {
      "memory_store_id": "memory_store_id",
      "type": "memory_store"
    }
  ],
  "session_id": "session_id",
  "status": "pending",
  "type": "dream",
  "usage": {
    "cache_creation_input_tokens": 0,
    "cache_read_input_tokens": 0,
    "input_tokens": 0,
    "output_tokens": 0
  }
}
```

## Example (Claude Platform on AWS)

```bash
curl https://aws-external-anthropic.$AWS_REGION.api.aws/v1/dreams/$DREAM_ID/cancel \
    -X POST \
    -H 'anthropic-version: 2026-10-21' \
    -H 'anthropic-beta: dreaming-2026-04-21' \
    --aws-sigv4 "aws:amz:$AWS_REGION:aws-external-anthropic" \
    --user "$AWS_ACCESS_KEY_ID:$AWS_SECRET_ACCESS_KEY" \
    -H "x-amz-security-token: $AWS_SESSION_TOKEN" \
    -H "anthropic-workspace-id: $ANTHROPIC_AWS_WORKSPACE_ID"
```

## Example (Google Cloud, Anthropic managed)

```bash
curl https://claude.googleapis.com/v1/projects/$ANTHROPIC_GOOGLE_CLOUD_PROJECT/locations/global/workspaces/$ANTHROPIC_GOOGLE_CLOUD_WORKSPACE_ID/invoke/v1/dreams/$DREAM_ID/cancel \
    -X POST \
    -H 'Content-Length: 0' \
    -H 'anthropic-version: 2026-10-21' \
    -H 'anthropic-beta: dreaming-2026-04-21' \
    -H "Authorization: Bearer $(gcloud auth application-default print-access-token)"
```