---
title: Cancel a Message Batch
url: https://platform.claude.com/docs/en/api/beta/messages/batches/cancel
---

# Cancel a Message Batch

**POST** `/v1/messages/batches/{message_batch_id}/cancel`

Batches may be canceled any time before processing ends. Once cancellation is initiated, the batch enters a `canceling` state, at which time the system may complete any in-progress, non-interruptible requests before finalizing cancellation.

The number of canceled requests is specified in `request_counts`. To determine which requests were canceled, check the individual results within the batch. Note that cancellation may not result in any canceled requests if they were non-interruptible.

Learn more about the Message Batches API in our [user guide](https://platform.claude.com/docs/en/build-with-claude/batch-processing?sdk=http)

## Path parameters

- `message_batch_id: string`

  ID of the Message Batch.

## Headers

- `"anthropic-version": optional string`

  The version of the Claude API you want to use.

  Read more about versioning and our version history [here](https://platform.claude.com/docs/en/api/versioning?sdk=http).

- `"anthropic-beta": optional array of AnthropicBeta`

  Optional header to specify the beta version(s) you want to use.

  - `string`

  - `"computer-use-2024-10-22"`

  - `"computer-use-2025-01-24"`

  - `"output-128k-2025-02-19"`

  - `"mcp-client-2025-04-04"`

  - `"mcp-client-2025-11-20"`

  - `"dev-full-thinking-2025-05-14"`

  - `"interleaved-thinking-2025-05-14"`

  - `"code-execution-2025-05-22"`

  - `"context-1m-2025-08-07"`

  - `"context-management-2025-06-27"`

  - `"model-context-window-exceeded-2025-08-26"`

  - `"fast-mode-2026-02-01"`

  - `"output-300k-2026-03-24"`

  - `"user-profiles-2026-03-24"`

  - `"user-profiles-2026-08-18"`

  - `"user-profiles-2026-09-04"`

  - `"advisor-tool-2026-03-01"`

  - `"managed-agents-2026-04-01"`

  - `"dreaming-2026-04-21"`

  - `"thinking-token-count-2026-05-13"`

  - `"server-side-fallback-2026-06-01"`

  - `"server-side-fallback-2026-07-01"`

  - `"fallback-credit-2026-06-01"`

  - `"fallback-credit-2026-07-01"`

  - `"agent-memory-2026-07-22"`

  - `"mid-conversation-tool-changes-2026-07-01"`

  - `"compact-2026-01-12"`

  - `"computer-use-2025-11-24"`

  - `"mcp-tunnels-2026-06-22"`

  - `"structured-outputs-2025-11-13"`

  - `"task-budgets-2026-03-13"`

  - `"thinking-display-updates-2026-08-18"`

  - `"mid-conversation-output-config-2026-07-01"`

  - `"thinking-binding-controls-2026-08-01"`

  - `"mid-conversation-system-clear-at-2026-08-21"`

  - `"compact-2026-09-04"`

  - `"inline-tools-2026-09-15"`

  - `"mcp-client-2026-09-15"`

  - `"ce-plugins-2026-09-01"`

  - `"spend-limit-reads-2026-09-26"`

  - `"telemetry-destinations-2026-08-11"`

  - `"webhooks-2026-10-07"`

  - `"admin-user-sign-out-2026-10-08"`

  - `"message-threads-2026-08-12"`

  - `"analytics-usage-cost-2026-08-24"`

  - `"experimental-claude-tag-2026-10-21"`

  - `"admin-ip-allowlist-2026-10-22"`

  - `"ce-claude-code-managed-settings-2026-10-06"`

  - `"ce-connectors-2026-09-16"`

  - `"ce-project-tags-2026-10-09"`

  - `"efs-2026-10-01"`

  - `"google-managed-data-controls-2026-09-01"`

  - `"mcp-client-2026-11-21"`

  - `"platform-efs-attestation-2026-11-05"`

  - `"resumption-2026-10-08"`

  - `"thinking-display-titles-2026-12-01"`

  - `"user-profiles-billing-2026-10-01"`

- `"anthropic-workspace-id": optional string`

  Optional header to select the Workspace for this request. The value is a Workspace ID (for example, `wrkspc_011CZkZaBF1tNoB5wlCeusgy`).

  Only needed for credentials that can act on more than one Workspace. A credential that belongs to a specific Workspace may omit it; if sent, it must match that Workspace.

## Returns

- `BetaMessageBatch object`

  - `type: "message_batch"`

    Object type.

    For Message Batches, this is always `"message_batch"`.

    default: message_batch

  - `id: string`

    Unique object identifier.

    The format and length of IDs may change over time.

  - `archived_at: string or null`

    RFC 3339 datetime string representing the time at which the Message Batch was archived and its results became unavailable.

    format: date-time

  - `cancel_initiated_at: string or null`

    RFC 3339 datetime string representing the time at which cancellation was initiated for the Message Batch. Specified only if cancellation was initiated.

    format: date-time

  - `created_at: string`

    RFC 3339 datetime string representing the time at which the Message Batch was created.

    format: date-time

  - `ended_at: string or null`

    RFC 3339 datetime string representing the time at which processing for the Message Batch ended. Specified only once processing ends.

    Processing ends when every request in a Message Batch has either succeeded, errored, canceled, or expired.

    format: date-time

  - `expires_at: string`

    RFC 3339 datetime string representing the time at which the Message Batch will expire and end processing, which is 24 hours after creation.

    format: date-time

  - `processing_status: "in_progress" or "canceling" or "ended"`

    Processing status of the Message Batch.

    - `"in_progress"`

    - `"canceling"`

    - `"ended"`

  - `request_counts: BetaMessageBatchRequestCounts`

    Tallies requests within the Message Batch, categorized by their status.

    Requests start as `processing` and move to one of the other statuses only once processing of the entire batch ends. The sum of all values always matches the total number of requests in the batch.

    - `canceled: number`

      Number of requests in the Message Batch that have been canceled.

      This is zero until processing of the entire Message Batch has ended.

      default: 0

    - `errored: number`

      Number of requests in the Message Batch that encountered an error.

      This is zero until processing of the entire Message Batch has ended.

      default: 0

    - `expired: number`

      Number of requests in the Message Batch that have expired.

      This is zero until processing of the entire Message Batch has ended.

      default: 0

    - `processing: number`

      Number of requests in the Message Batch that are processing.

      default: 0

    - `succeeded: number`

      Number of requests in the Message Batch that have completed successfully.

      This is zero until processing of the entire Message Batch has ended.

      default: 0

  - `results_url: string or null`

    URL to a `.jsonl` file containing the results of the Message Batch requests. Specified only once processing ends.

    Results in the file are not guaranteed to be in the same order as requests. Use the `custom_id` field to match results to requests.

## Errors

Any method can also return the general [HTTP errors](https://platform.claude.com/docs/en/api/errors?sdk=http).

Each code below is the value of `error.details.error_code` in the response body.

- `claude_code_key_creator_not_member` (HTTP status 400)

  The API key belongs to the Claude Code workspace, and the user who created it is no longer a member of the organization or of that workspace.

- `organization_on_hold` (HTTP status 400)

  Anthropic has disabled the organization for trust and safety reasons. An organization disabled for any other reason, such as billing, does not get this code. `appeal_url`, when present, is where the organization can appeal.

## Example

```bash
curl https://api.anthropic.com/v1/messages/batches/$MESSAGE_BATCH_ID/cancel \
    -X POST \
    -H 'Content-Length: 0' \
    -H 'anthropic-version: 2026-10-21' \
    -H "Authorization: Bearer $ANTHROPIC_API_KEY"
```

### Response (200)

```json
{
  "id": "msgbatch_013Zva2CMHLNnXjNJJKqJ2EF",
  "archived_at": "2024-08-20T18:37:24.100435Z",
  "cancel_initiated_at": "2024-08-20T18:37:24.100435Z",
  "created_at": "2024-08-20T18:37:24.100435Z",
  "ended_at": "2024-08-20T18:37:24.100435Z",
  "expires_at": "2024-08-20T18:37:24.100435Z",
  "processing_status": "in_progress",
  "request_counts": {
    "canceled": 10,
    "errored": 30,
    "expired": 10,
    "processing": 100,
    "succeeded": 50
  },
  "results_url": "https://api.anthropic.com/v1/messages/batches/msgbatch_013Zva2CMHLNnXjNJJKqJ2EF/results",
  "type": "message_batch"
}
```

## Example (Claude Platform on AWS)

```bash
curl https://aws-external-anthropic.$AWS_REGION.api.aws/v1/messages/batches/$MESSAGE_BATCH_ID/cancel \
    -X POST \
    -H 'anthropic-version: 2026-10-21' \
    --aws-sigv4 "aws:amz:$AWS_REGION:aws-external-anthropic" \
    --user "$AWS_ACCESS_KEY_ID:$AWS_SECRET_ACCESS_KEY" \
    -H "x-amz-security-token: $AWS_SESSION_TOKEN" \
    -H "anthropic-workspace-id: $ANTHROPIC_AWS_WORKSPACE_ID"
```

## Example (Google Cloud, Anthropic managed)

```bash
curl https://claude.googleapis.com/v1/projects/$ANTHROPIC_GOOGLE_CLOUD_PROJECT/locations/global/workspaces/$ANTHROPIC_GOOGLE_CLOUD_WORKSPACE_ID/invoke/v1/messages/batches/$MESSAGE_BATCH_ID/cancel \
    -X POST \
    -H 'Content-Length: 0' \
    -H 'anthropic-version: 2026-10-21' \
    -H "Authorization: Bearer $(gcloud auth application-default print-access-token)"
```