---
title: Cases
url: https://platform.claude.com/docs/en/api/beta/compliance/review/cases
---

# Cases

## List Review Cases

**GET** `/v1/compliance/review/cases`

List the review cases of every organization that the API key can reach, newest first by default. Both open and closed cases are returned unless `status` is set.

To sync, store the largest `updated_at` you have read, and send it as the at-or-after filter on `updated_at`, sorted by `updated_at` ascending. That finds new cases, newly closed cases, and cases with a new notice. Read every page, match results by `id`, and store the new largest value after the last page.

A request with the `anthropic-user-profile-id` header and no `user_profile_id` parameter returns a 400 error.

An Admin API key with the `read:compliance_review_cases` scope can call this endpoint.

### Query parameters

- `"created_at[gt]": optional string`

  Return only cases whose `created_at` is after this time.

  format: date-time

- `"created_at[gte]": optional string`

  Return only cases whose `created_at` is at or after this time.

  format: date-time

- `"created_at[lt]": optional string`

  Return only cases whose `created_at` is before this time.

  format: date-time

- `"created_at[lte]": optional string`

  Return only cases whose `created_at` is at or before this time.

  format: date-time

- `limit: optional number`

  Number of cases to return per page, between 1 and 100. Defaults to 20.

  format: int32

- `order: optional BetaComplianceReviewOrder`

  Sort direction, by `order_by` and then by `id`. Defaults to `desc`.

  - `"asc"`

    Oldest first.

  - `"desc"`

    Newest first.

- `order_by: optional BetaComplianceReviewCaseOrderBy`

  The field to sort by. Defaults to `created_at`.

  - `"created_at"`

    Sort by when Anthropic sent the case.

  - `"updated_at"`

    Sort by when the case last changed.

- `page: optional string`

  Opaque cursor from a previous response's `next_page`. Leave it out to get the first page. A cursor works only with the filters and sort order of the request that returned it.

- `status: optional BetaComplianceReviewCaseStatusFilter`

  Return only cases with this status. Leave it out to get both open and closed cases.

  - `"open"`

    Cases that Anthropic is waiting for a response to.

  - `"closed"`

    Cases that Anthropic has stopped waiting on.

- `"updated_at[gt]": optional string`

  Return only cases whose `updated_at` is after this time.

  format: date-time

- `"updated_at[gte]": optional string`

  Return cases whose `updated_at` is at or after this time. Cases slightly older than this time are also returned, so that a sync misses no change.

  format: date-time

- `"updated_at[lt]": optional string`

  Return only cases whose `updated_at` is before this time.

  format: date-time

- `"updated_at[lte]": optional string`

  Return only cases whose `updated_at` is at or before this time.

  format: date-time

- `user_profile_id: optional string`

  Return only cases where a message's `user_profile_id` is this ID, including cases that also have messages of other user profiles. A case stops matching once its messages' `user_profile_id` is null. An ID that matches no reachable case returns no cases. A request that sends the `anthropic-user-profile-id` header without this parameter returns a 400 error.

### Headers

- `"anthropic-version": optional string`

  The version of the Claude API you want to use.

  Read more about versioning and our version history [here](https://platform.claude.com/docs/en/api/versioning?sdk=http).

- `"anthropic-beta": optional array of AnthropicBeta`

  Optional header to specify the beta version(s) you want to use.

  - `string`

  - `"computer-use-2024-10-22"`

  - `"computer-use-2025-01-24"`

  - `"output-128k-2025-02-19"`

  - `"mcp-client-2025-04-04"`

  - `"mcp-client-2025-11-20"`

  - `"dev-full-thinking-2025-05-14"`

  - `"interleaved-thinking-2025-05-14"`

  - `"code-execution-2025-05-22"`

  - `"context-1m-2025-08-07"`

  - `"context-management-2025-06-27"`

  - `"model-context-window-exceeded-2025-08-26"`

  - `"fast-mode-2026-02-01"`

  - `"output-300k-2026-03-24"`

  - `"user-profiles-2026-03-24"`

  - `"user-profiles-2026-08-18"`

  - `"user-profiles-2026-09-04"`

  - `"advisor-tool-2026-03-01"`

  - `"managed-agents-2026-04-01"`

  - `"dreaming-2026-04-21"`

  - `"thinking-token-count-2026-05-13"`

  - `"server-side-fallback-2026-06-01"`

  - `"server-side-fallback-2026-07-01"`

  - `"fallback-credit-2026-06-01"`

  - `"fallback-credit-2026-07-01"`

  - `"agent-memory-2026-07-22"`

  - `"mid-conversation-tool-changes-2026-07-01"`

  - `"compact-2026-01-12"`

  - `"computer-use-2025-11-24"`

  - `"mcp-tunnels-2026-06-22"`

  - `"structured-outputs-2025-11-13"`

  - `"task-budgets-2026-03-13"`

  - `"thinking-display-updates-2026-08-18"`

  - `"mid-conversation-output-config-2026-07-01"`

  - `"thinking-binding-controls-2026-08-01"`

  - `"mid-conversation-system-clear-at-2026-08-21"`

  - `"compact-2026-09-04"`

  - `"inline-tools-2026-09-15"`

  - `"mcp-client-2026-09-15"`

  - `"ce-plugins-2026-09-01"`

  - `"spend-limit-reads-2026-09-26"`

  - `"telemetry-destinations-2026-08-11"`

  - `"webhooks-2026-10-07"`

  - `"admin-user-sign-out-2026-10-08"`

  - `"message-threads-2026-08-12"`

  - `"analytics-usage-cost-2026-08-24"`

  - `"experimental-claude-tag-2026-10-21"`

  - `"admin-ip-allowlist-2026-10-22"`

  - `"ce-claude-code-managed-settings-2026-10-06"`

  - `"ce-connectors-2026-09-16"`

  - `"ce-project-tags-2026-10-09"`

  - `"efs-2026-10-01"`

  - `"google-managed-data-controls-2026-09-01"`

  - `"mcp-client-2026-11-21"`

  - `"platform-efs-attestation-2026-11-05"`

  - `"resumption-2026-10-08"`

  - `"thinking-display-titles-2026-12-01"`

  - `"user-profiles-billing-2026-10-01"`

### Returns

- `data: array of BetaComplianceReviewCase`

  The cases on this page.

  - `type: "compliance_review_case"`

    The object type, always `compliance_review_case`.

  - `id: string`

    The unique ID of the case (`rvc_...`).

  - `created_at: string`

    When Anthropic sent the case. The time you have to respond starts here.

    format: date-time

  - `enforcement_actions: array of BetaComplianceReviewCaseAction`

    The enforcement actions that Anthropic recorded on the case, oldest first. Anthropic can add actions after sending the case. An action will stay in the list even if Anthropic lifts it.

    - `BetaComplianceReviewRefusalAction object`

      At least one listed message ended in a refusal.

      - `type: "refusal"`

    - `BetaComplianceReviewWarningLetterAction object`

      Anthropic emailed the organization a warning.

      - `type: "warning_letter"`

    - `BetaComplianceReviewOrganizationBannedAction object`

      Anthropic suspended the whole organization.

      - `type: "organization_banned"`

  - `organization_id: string`

    The UUID of the organization that sent the flagged messages, which the case belongs to.

  - `policy_categories: array of BetaComplianceReviewPolicyCategory`

    Anthropic's labels for why the messages were flagged, such as `cyber` or `fraud`. There is at least one. New values can appear, so accept a value that you don't know.

    - `"cyber"`

    - `"bio"`

    - `"chem"`

    - `"radnuc"`

    - `"cgw"`

    - `"mgw"`

    - `"io"`

    - `"fraud"`

    - `"violent_extremism"`

    - `"surveillance"`

    - `"human_exploitation"`

    - `"self_harm"`

    - `"adult_content"`

    - `"reasoning_extraction"`

    - `"frontier_llm"`

    - `"compromised_key"`

    - `"benign"`

    - `"other"`

    - `"undetermined"`

  - `status: BetaComplianceReviewCaseStatus`

    Whether Anthropic is still waiting for a response.

    - `BetaComplianceReviewCaseOpen object`

      Anthropic is waiting for a response to the case.

      - `type: "open"`

    - `BetaComplianceReviewCaseClosed object`

      Anthropic has stopped waiting for a response. A closed case stays closed.

      - `type: "closed"`

      - `reason: BetaComplianceReviewCaseCloseReason`

        Why the case closed. It doesn't change afterwards.

        - `type: "responded" or "window_ended" or "ended_by_anthropic"`

          `responded` means that Anthropic recorded a response. `window_ended` means that the time to respond ended with no response. `ended_by_anthropic` means that Anthropic ended the case before that time was over. New values can appear, so accept a value that you don't know.

          - `"responded"`

          - `"window_ended"`

          - `"ended_by_anthropic"`

  - `transcripts: array of BetaComplianceReviewTranscript`

    The flagged messages. There is at least one, and the list isn't paginated.

    - `item_id: string`

      The ID of the flagged message.

    - `user_profile_id: string or null`

      The ID of the user profile that the message belongs to. Null when the message belongs to none, or when the profile can no longer be looked up.

  - `updated_at: string`

    When the case last changed. It changes when Anthropic sends the case, when the case closes, and when Anthropic sends a notice about the case.

    format: date-time

  - `workspace_id: string or null`

    The ID of the workspace that sent the flagged messages (`wrkspc_...`). Null when the messages have no workspace, and it can be null for the default workspace.

  - `enforcement_action: BetaComplianceReviewEnforcementAction or null`

    **Deprecated**: Use `enforcement_actions` instead. It also lists warnings and bans.

    The case's refusal. Null when no refusal applied to the case. This field never has another type.

    - `BetaComplianceReviewRefusalAction object`

      At least one listed message ended in a refusal.

- `next_page: string or null`

  Cursor for the next page. Null on the last page. A page can be short or empty while this is set.

### Example

```bash
curl https://api.anthropic.com/v1/compliance/review/cases \
    -H 'anthropic-version: 2026-10-21' \
    -H "Authorization: Bearer $ANTHROPIC_API_KEY"
```

#### Response (200)

```json
{
  "data": [
    {
      "id": "id",
      "created_at": "2019-12-27T18:11:19.117Z",
      "enforcement_action": {
        "type": "refusal"
      },
      "enforcement_actions": [
        {
          "type": "refusal"
        }
      ],
      "organization_id": "organization_id",
      "policy_categories": [
        "cyber"
      ],
      "status": {
        "type": "open"
      },
      "transcripts": [
        {
          "item_id": "item_id",
          "user_profile_id": "user_profile_id"
        }
      ],
      "type": "compliance_review_case",
      "updated_at": "2019-12-27T18:11:19.117Z",
      "workspace_id": "workspace_id"
    }
  ],
  "next_page": "next_page"
}
```

### Example (Claude Platform on AWS)

```bash
curl https://aws-external-anthropic.$AWS_REGION.api.aws/v1/compliance/review/cases \
    -H 'anthropic-version: 2026-10-21' \
    --aws-sigv4 "aws:amz:$AWS_REGION:aws-external-anthropic" \
    --user "$AWS_ACCESS_KEY_ID:$AWS_SECRET_ACCESS_KEY" \
    -H "x-amz-security-token: $AWS_SESSION_TOKEN" \
    -H "anthropic-workspace-id: $ANTHROPIC_AWS_WORKSPACE_ID"
```

### Example (Google Cloud, Anthropic managed)

```bash
curl https://claude.googleapis.com/v1/projects/$ANTHROPIC_GOOGLE_CLOUD_PROJECT/locations/global/claudeOrganization/invoke/v1/compliance/review/cases \
    -H 'anthropic-version: 2026-10-21' \
    -H "Authorization: Bearer $(gcloud auth application-default print-access-token)"
```

## Get Review Case

**GET** `/v1/compliance/review/cases/{case_id}`

Read one review case.

A case that the API key can't reach, or that Anthropic hasn't sent, returns the same 404 as a case that doesn't exist.

An Admin API key with the `read:compliance_review_cases` scope can call this endpoint.

### Path parameters

- `case_id: string`

  The ID of the case (`rvc_...`).

### Headers

- `"anthropic-version": optional string`

  The version of the Claude API you want to use.

  Read more about versioning and our version history [here](https://platform.claude.com/docs/en/api/versioning?sdk=http).

- `"anthropic-beta": optional array of AnthropicBeta`

  Optional header to specify the beta version(s) you want to use.

  - `string`

  - `"computer-use-2024-10-22"`

  - `"computer-use-2025-01-24"`

  - `"output-128k-2025-02-19"`

  - `"mcp-client-2025-04-04"`

  - `"mcp-client-2025-11-20"`

  - `"dev-full-thinking-2025-05-14"`

  - `"interleaved-thinking-2025-05-14"`

  - `"code-execution-2025-05-22"`

  - `"context-1m-2025-08-07"`

  - `"context-management-2025-06-27"`

  - `"model-context-window-exceeded-2025-08-26"`

  - `"fast-mode-2026-02-01"`

  - `"output-300k-2026-03-24"`

  - `"user-profiles-2026-03-24"`

  - `"user-profiles-2026-08-18"`

  - `"user-profiles-2026-09-04"`

  - `"advisor-tool-2026-03-01"`

  - `"managed-agents-2026-04-01"`

  - `"dreaming-2026-04-21"`

  - `"thinking-token-count-2026-05-13"`

  - `"server-side-fallback-2026-06-01"`

  - `"server-side-fallback-2026-07-01"`

  - `"fallback-credit-2026-06-01"`

  - `"fallback-credit-2026-07-01"`

  - `"agent-memory-2026-07-22"`

  - `"mid-conversation-tool-changes-2026-07-01"`

  - `"compact-2026-01-12"`

  - `"computer-use-2025-11-24"`

  - `"mcp-tunnels-2026-06-22"`

  - `"structured-outputs-2025-11-13"`

  - `"task-budgets-2026-03-13"`

  - `"thinking-display-updates-2026-08-18"`

  - `"mid-conversation-output-config-2026-07-01"`

  - `"thinking-binding-controls-2026-08-01"`

  - `"mid-conversation-system-clear-at-2026-08-21"`

  - `"compact-2026-09-04"`

  - `"inline-tools-2026-09-15"`

  - `"mcp-client-2026-09-15"`

  - `"ce-plugins-2026-09-01"`

  - `"spend-limit-reads-2026-09-26"`

  - `"telemetry-destinations-2026-08-11"`

  - `"webhooks-2026-10-07"`

  - `"admin-user-sign-out-2026-10-08"`

  - `"message-threads-2026-08-12"`

  - `"analytics-usage-cost-2026-08-24"`

  - `"experimental-claude-tag-2026-10-21"`

  - `"admin-ip-allowlist-2026-10-22"`

  - `"ce-claude-code-managed-settings-2026-10-06"`

  - `"ce-connectors-2026-09-16"`

  - `"ce-project-tags-2026-10-09"`

  - `"efs-2026-10-01"`

  - `"google-managed-data-controls-2026-09-01"`

  - `"mcp-client-2026-11-21"`

  - `"platform-efs-attestation-2026-11-05"`

  - `"resumption-2026-10-08"`

  - `"thinking-display-titles-2026-12-01"`

  - `"user-profiles-billing-2026-10-01"`

### Returns

- `BetaComplianceReviewCase object`

  A record of an organization's messages that Anthropic flagged and sent to the organization to review. It lists the messages by ID and doesn't include their content.

  - `type: "compliance_review_case"`

    The object type, always `compliance_review_case`.

  - `id: string`

    The unique ID of the case (`rvc_...`).

  - `created_at: string`

    When Anthropic sent the case. The time you have to respond starts here.

    format: date-time

  - `enforcement_actions: array of BetaComplianceReviewCaseAction`

    The enforcement actions that Anthropic recorded on the case, oldest first. Anthropic can add actions after sending the case. An action will stay in the list even if Anthropic lifts it.

    - `BetaComplianceReviewRefusalAction object`

      At least one listed message ended in a refusal.

      - `type: "refusal"`

    - `BetaComplianceReviewWarningLetterAction object`

      Anthropic emailed the organization a warning.

      - `type: "warning_letter"`

    - `BetaComplianceReviewOrganizationBannedAction object`

      Anthropic suspended the whole organization.

      - `type: "organization_banned"`

  - `organization_id: string`

    The UUID of the organization that sent the flagged messages, which the case belongs to.

  - `policy_categories: array of BetaComplianceReviewPolicyCategory`

    Anthropic's labels for why the messages were flagged, such as `cyber` or `fraud`. There is at least one. New values can appear, so accept a value that you don't know.

    - `"cyber"`

    - `"bio"`

    - `"chem"`

    - `"radnuc"`

    - `"cgw"`

    - `"mgw"`

    - `"io"`

    - `"fraud"`

    - `"violent_extremism"`

    - `"surveillance"`

    - `"human_exploitation"`

    - `"self_harm"`

    - `"adult_content"`

    - `"reasoning_extraction"`

    - `"frontier_llm"`

    - `"compromised_key"`

    - `"benign"`

    - `"other"`

    - `"undetermined"`

  - `status: BetaComplianceReviewCaseStatus`

    Whether Anthropic is still waiting for a response.

    - `BetaComplianceReviewCaseOpen object`

      Anthropic is waiting for a response to the case.

      - `type: "open"`

    - `BetaComplianceReviewCaseClosed object`

      Anthropic has stopped waiting for a response. A closed case stays closed.

      - `type: "closed"`

      - `reason: BetaComplianceReviewCaseCloseReason`

        Why the case closed. It doesn't change afterwards.

        - `type: "responded" or "window_ended" or "ended_by_anthropic"`

          `responded` means that Anthropic recorded a response. `window_ended` means that the time to respond ended with no response. `ended_by_anthropic` means that Anthropic ended the case before that time was over. New values can appear, so accept a value that you don't know.

          - `"responded"`

          - `"window_ended"`

          - `"ended_by_anthropic"`

  - `transcripts: array of BetaComplianceReviewTranscript`

    The flagged messages. There is at least one, and the list isn't paginated.

    - `item_id: string`

      The ID of the flagged message.

    - `user_profile_id: string or null`

      The ID of the user profile that the message belongs to. Null when the message belongs to none, or when the profile can no longer be looked up.

  - `updated_at: string`

    When the case last changed. It changes when Anthropic sends the case, when the case closes, and when Anthropic sends a notice about the case.

    format: date-time

  - `workspace_id: string or null`

    The ID of the workspace that sent the flagged messages (`wrkspc_...`). Null when the messages have no workspace, and it can be null for the default workspace.

  - `enforcement_action: BetaComplianceReviewEnforcementAction or null`

    **Deprecated**: Use `enforcement_actions` instead. It also lists warnings and bans.

    The case's refusal. Null when no refusal applied to the case. This field never has another type.

    - `BetaComplianceReviewRefusalAction object`

      At least one listed message ended in a refusal.

### Example

```bash
curl https://api.anthropic.com/v1/compliance/review/cases/$CASE_ID \
    -H 'anthropic-version: 2026-10-21' \
    -H "Authorization: Bearer $ANTHROPIC_API_KEY"
```

#### Response (200)

```json
{
  "id": "id",
  "created_at": "2019-12-27T18:11:19.117Z",
  "enforcement_action": {
    "type": "refusal"
  },
  "enforcement_actions": [
    {
      "type": "refusal"
    }
  ],
  "organization_id": "organization_id",
  "policy_categories": [
    "cyber"
  ],
  "status": {
    "type": "open"
  },
  "transcripts": [
    {
      "item_id": "item_id",
      "user_profile_id": "user_profile_id"
    }
  ],
  "type": "compliance_review_case",
  "updated_at": "2019-12-27T18:11:19.117Z",
  "workspace_id": "workspace_id"
}
```

### Example (Claude Platform on AWS)

```bash
curl https://aws-external-anthropic.$AWS_REGION.api.aws/v1/compliance/review/cases/$CASE_ID \
    -H 'anthropic-version: 2026-10-21' \
    --aws-sigv4 "aws:amz:$AWS_REGION:aws-external-anthropic" \
    --user "$AWS_ACCESS_KEY_ID:$AWS_SECRET_ACCESS_KEY" \
    -H "x-amz-security-token: $AWS_SESSION_TOKEN" \
    -H "anthropic-workspace-id: $ANTHROPIC_AWS_WORKSPACE_ID"
```

### Example (Google Cloud, Anthropic managed)

```bash
curl https://claude.googleapis.com/v1/projects/$ANTHROPIC_GOOGLE_CLOUD_PROJECT/locations/global/claudeOrganization/invoke/v1/compliance/review/cases/$CASE_ID \
    -H 'anthropic-version: 2026-10-21' \
    -H "Authorization: Bearer $(gcloud auth application-default print-access-token)"
```

## Respond to Review Case

**POST** `/v1/compliance/review/cases/{case_id}/respond`

Send your conclusion on a review case. A response closes the case, and a closed case can't be reopened.

Only the first response counts. A request is safe to send again: if the closed case has a response with the same field values, in any list order, the API returns 200 and changes nothing. If the closed case has a different response, or none, the API returns a 400 with `case_closed` in `error.details.error_code`.

If your end customer reviews this case instead of you, the API returns a 403 with `case_reviewed_by_end_customer` in `error.details.error_code`.

An Admin API key with the `write:compliance_review_cases` scope can call this endpoint.

### Path parameters

- `case_id: string`

  The ID of the case (`rvc_...`).

### Headers

- `"anthropic-version": optional string`

  The version of the Claude API you want to use.

  Read more about versioning and our version history [here](https://platform.claude.com/docs/en/api/versioning?sdk=http).

- `"anthropic-beta": optional array of AnthropicBeta`

  Optional header to specify the beta version(s) you want to use.

  - `string`

  - `"computer-use-2024-10-22"`

  - `"computer-use-2025-01-24"`

  - `"output-128k-2025-02-19"`

  - `"mcp-client-2025-04-04"`

  - `"mcp-client-2025-11-20"`

  - `"dev-full-thinking-2025-05-14"`

  - `"interleaved-thinking-2025-05-14"`

  - `"code-execution-2025-05-22"`

  - `"context-1m-2025-08-07"`

  - `"context-management-2025-06-27"`

  - `"model-context-window-exceeded-2025-08-26"`

  - `"fast-mode-2026-02-01"`

  - `"output-300k-2026-03-24"`

  - `"user-profiles-2026-03-24"`

  - `"user-profiles-2026-08-18"`

  - `"user-profiles-2026-09-04"`

  - `"advisor-tool-2026-03-01"`

  - `"managed-agents-2026-04-01"`

  - `"dreaming-2026-04-21"`

  - `"thinking-token-count-2026-05-13"`

  - `"server-side-fallback-2026-06-01"`

  - `"server-side-fallback-2026-07-01"`

  - `"fallback-credit-2026-06-01"`

  - `"fallback-credit-2026-07-01"`

  - `"agent-memory-2026-07-22"`

  - `"mid-conversation-tool-changes-2026-07-01"`

  - `"compact-2026-01-12"`

  - `"computer-use-2025-11-24"`

  - `"mcp-tunnels-2026-06-22"`

  - `"structured-outputs-2025-11-13"`

  - `"task-budgets-2026-03-13"`

  - `"thinking-display-updates-2026-08-18"`

  - `"mid-conversation-output-config-2026-07-01"`

  - `"thinking-binding-controls-2026-08-01"`

  - `"mid-conversation-system-clear-at-2026-08-21"`

  - `"compact-2026-09-04"`

  - `"inline-tools-2026-09-15"`

  - `"mcp-client-2026-09-15"`

  - `"ce-plugins-2026-09-01"`

  - `"spend-limit-reads-2026-09-26"`

  - `"telemetry-destinations-2026-08-11"`

  - `"webhooks-2026-10-07"`

  - `"admin-user-sign-out-2026-10-08"`

  - `"message-threads-2026-08-12"`

  - `"analytics-usage-cost-2026-08-24"`

  - `"experimental-claude-tag-2026-10-21"`

  - `"admin-ip-allowlist-2026-10-22"`

  - `"ce-claude-code-managed-settings-2026-10-06"`

  - `"ce-connectors-2026-09-16"`

  - `"ce-project-tags-2026-10-09"`

  - `"efs-2026-10-01"`

  - `"google-managed-data-controls-2026-09-01"`

  - `"mcp-client-2026-11-21"`

  - `"platform-efs-attestation-2026-11-05"`

  - `"resumption-2026-10-08"`

  - `"thinking-display-titles-2026-12-01"`

  - `"user-profiles-billing-2026-10-01"`

### Body parameters

- `determination: BetaComplianceReviewDetermination`

  Your conclusion on the case as a whole. Anthropic doesn't check it against `verdicts`.

  - `"violation"`

    The messages violated a policy.

  - `"no_violation"`

    The messages violated no policy.

- `policy_categories: optional array of BetaComplianceReviewViolatedPolicyCategory`

  The policy categories that you found were violated. Send one to four with `violation`, and none with `no_violation`. They need not match the case's own. Each value is one of `cyber`, `bio`, `chem`, `radnuc` (radiological or nuclear weapons), `cgw` (conventional weapons), `mgw` (military-grade weapons systems), `io` (influence operations), `fraud`, `violent_extremism`, `surveillance`, `human_exploitation`, `self_harm`, `adult_content`, `reasoning_extraction`, `frontier_llm` (use of the model to accelerate frontier AI research and development in restricted ways), `compromised_key` or `other`, and can appear once.

  - `"cyber"`

  - `"bio"`

  - `"chem"`

  - `"radnuc"`

  - `"cgw"`

  - `"mgw"`

  - `"io"`

  - `"fraud"`

  - `"violent_extremism"`

  - `"surveillance"`

  - `"human_exploitation"`

  - `"self_harm"`

  - `"adult_content"`

  - `"reasoning_extraction"`

  - `"frontier_llm"`

  - `"compromised_key"`

  - `"other"`

- `verdicts: optional array of BetaComplianceReviewVerdictParam`

  Your conclusions on individual messages of the case. They need not cover every message, and each `item_id` can appear once.

  - `determination: BetaComplianceReviewDetermination`

    Your conclusion on this message.

  - `item_id: string`

    The `item_id` of one of the case's `transcripts`.

  - `policy_category: optional BetaComplianceReviewViolatedPolicyCategory or null`

    The policy category that this message violated, from the values that the request's `policy_categories` accepts. Optional with `violation`. Leave it out with `no_violation`.

    - `"cyber"`

    - `"bio"`

    - `"chem"`

    - `"radnuc"`

    - `"cgw"`

    - `"mgw"`

    - `"io"`

    - `"fraud"`

    - `"violent_extremism"`

    - `"surveillance"`

    - `"human_exploitation"`

    - `"self_harm"`

    - `"adult_content"`

    - `"reasoning_extraction"`

    - `"frontier_llm"`

    - `"compromised_key"`

    - `"other"`

### Returns

- `BetaComplianceReviewCase object`

  A record of an organization's messages that Anthropic flagged and sent to the organization to review. It lists the messages by ID and doesn't include their content.

  - `type: "compliance_review_case"`

    The object type, always `compliance_review_case`.

  - `id: string`

    The unique ID of the case (`rvc_...`).

  - `created_at: string`

    When Anthropic sent the case. The time you have to respond starts here.

    format: date-time

  - `enforcement_actions: array of BetaComplianceReviewCaseAction`

    The enforcement actions that Anthropic recorded on the case, oldest first. Anthropic can add actions after sending the case. An action will stay in the list even if Anthropic lifts it.

    - `BetaComplianceReviewRefusalAction object`

      At least one listed message ended in a refusal.

      - `type: "refusal"`

    - `BetaComplianceReviewWarningLetterAction object`

      Anthropic emailed the organization a warning.

      - `type: "warning_letter"`

    - `BetaComplianceReviewOrganizationBannedAction object`

      Anthropic suspended the whole organization.

      - `type: "organization_banned"`

  - `organization_id: string`

    The UUID of the organization that sent the flagged messages, which the case belongs to.

  - `policy_categories: array of BetaComplianceReviewPolicyCategory`

    Anthropic's labels for why the messages were flagged, such as `cyber` or `fraud`. There is at least one. New values can appear, so accept a value that you don't know.

    - `"cyber"`

    - `"bio"`

    - `"chem"`

    - `"radnuc"`

    - `"cgw"`

    - `"mgw"`

    - `"io"`

    - `"fraud"`

    - `"violent_extremism"`

    - `"surveillance"`

    - `"human_exploitation"`

    - `"self_harm"`

    - `"adult_content"`

    - `"reasoning_extraction"`

    - `"frontier_llm"`

    - `"compromised_key"`

    - `"benign"`

    - `"other"`

    - `"undetermined"`

  - `status: BetaComplianceReviewCaseStatus`

    Whether Anthropic is still waiting for a response.

    - `BetaComplianceReviewCaseOpen object`

      Anthropic is waiting for a response to the case.

      - `type: "open"`

    - `BetaComplianceReviewCaseClosed object`

      Anthropic has stopped waiting for a response. A closed case stays closed.

      - `type: "closed"`

      - `reason: BetaComplianceReviewCaseCloseReason`

        Why the case closed. It doesn't change afterwards.

        - `type: "responded" or "window_ended" or "ended_by_anthropic"`

          `responded` means that Anthropic recorded a response. `window_ended` means that the time to respond ended with no response. `ended_by_anthropic` means that Anthropic ended the case before that time was over. New values can appear, so accept a value that you don't know.

          - `"responded"`

          - `"window_ended"`

          - `"ended_by_anthropic"`

  - `transcripts: array of BetaComplianceReviewTranscript`

    The flagged messages. There is at least one, and the list isn't paginated.

    - `item_id: string`

      The ID of the flagged message.

    - `user_profile_id: string or null`

      The ID of the user profile that the message belongs to. Null when the message belongs to none, or when the profile can no longer be looked up.

  - `updated_at: string`

    When the case last changed. It changes when Anthropic sends the case, when the case closes, and when Anthropic sends a notice about the case.

    format: date-time

  - `workspace_id: string or null`

    The ID of the workspace that sent the flagged messages (`wrkspc_...`). Null when the messages have no workspace, and it can be null for the default workspace.

  - `enforcement_action: BetaComplianceReviewEnforcementAction or null`

    **Deprecated**: Use `enforcement_actions` instead. It also lists warnings and bans.

    The case's refusal. Null when no refusal applied to the case. This field never has another type.

    - `BetaComplianceReviewRefusalAction object`

      At least one listed message ended in a refusal.

### Example

```bash
curl https://api.anthropic.com/v1/compliance/review/cases/$CASE_ID/respond \
    -H 'Content-Type: application/json' \
    -H 'anthropic-version: 2026-10-21' \
    -H "Authorization: Bearer $ANTHROPIC_API_KEY" \
    -d '{
          "determination": "no_violation"
        }'
```

#### Response (200)

```json
{
  "id": "id",
  "created_at": "2019-12-27T18:11:19.117Z",
  "enforcement_action": {
    "type": "refusal"
  },
  "enforcement_actions": [
    {
      "type": "refusal"
    }
  ],
  "organization_id": "organization_id",
  "policy_categories": [
    "cyber"
  ],
  "status": {
    "type": "open"
  },
  "transcripts": [
    {
      "item_id": "item_id",
      "user_profile_id": "user_profile_id"
    }
  ],
  "type": "compliance_review_case",
  "updated_at": "2019-12-27T18:11:19.117Z",
  "workspace_id": "workspace_id"
}
```

### Example (Claude Platform on AWS)

```bash
curl https://aws-external-anthropic.$AWS_REGION.api.aws/v1/compliance/review/cases/$CASE_ID/respond \
    -H 'Content-Type: application/json' \
    -H 'anthropic-version: 2026-10-21' \
    --aws-sigv4 "aws:amz:$AWS_REGION:aws-external-anthropic" \
    --user "$AWS_ACCESS_KEY_ID:$AWS_SECRET_ACCESS_KEY" \
    -H "x-amz-security-token: $AWS_SESSION_TOKEN" \
    -H "anthropic-workspace-id: $ANTHROPIC_AWS_WORKSPACE_ID" \
    -d '{
          "determination": "no_violation"
        }'
```

### Example (Google Cloud, Anthropic managed)

```bash
curl https://claude.googleapis.com/v1/projects/$ANTHROPIC_GOOGLE_CLOUD_PROJECT/locations/global/claudeOrganization/invoke/v1/compliance/review/cases/$CASE_ID/respond \
    -H 'Content-Type: application/json' \
    -H 'anthropic-version: 2026-10-21' \
    -H "Authorization: Bearer $(gcloud auth application-default print-access-token)" \
    -d '{
          "determination": "no_violation"
        }'
```

## Domain types

### Beta Compliance Review Case

- `BetaComplianceReviewCase object`

  A record of an organization's messages that Anthropic flagged and sent to the organization to review. It lists the messages by ID and doesn't include their content.

  - `type: "compliance_review_case"`

    The object type, always `compliance_review_case`.

  - `id: string`

    The unique ID of the case (`rvc_...`).

  - `created_at: string`

    When Anthropic sent the case. The time you have to respond starts here.

    format: date-time

  - `enforcement_actions: array of BetaComplianceReviewCaseAction`

    The enforcement actions that Anthropic recorded on the case, oldest first. Anthropic can add actions after sending the case. An action will stay in the list even if Anthropic lifts it.

    - `BetaComplianceReviewRefusalAction object`

      At least one listed message ended in a refusal.

      - `type: "refusal"`

    - `BetaComplianceReviewWarningLetterAction object`

      Anthropic emailed the organization a warning.

      - `type: "warning_letter"`

    - `BetaComplianceReviewOrganizationBannedAction object`

      Anthropic suspended the whole organization.

      - `type: "organization_banned"`

  - `organization_id: string`

    The UUID of the organization that sent the flagged messages, which the case belongs to.

  - `policy_categories: array of BetaComplianceReviewPolicyCategory`

    Anthropic's labels for why the messages were flagged, such as `cyber` or `fraud`. There is at least one. New values can appear, so accept a value that you don't know.

    - `"cyber"`

    - `"bio"`

    - `"chem"`

    - `"radnuc"`

    - `"cgw"`

    - `"mgw"`

    - `"io"`

    - `"fraud"`

    - `"violent_extremism"`

    - `"surveillance"`

    - `"human_exploitation"`

    - `"self_harm"`

    - `"adult_content"`

    - `"reasoning_extraction"`

    - `"frontier_llm"`

    - `"compromised_key"`

    - `"benign"`

    - `"other"`

    - `"undetermined"`

  - `status: BetaComplianceReviewCaseStatus`

    Whether Anthropic is still waiting for a response.

    - `BetaComplianceReviewCaseOpen object`

      Anthropic is waiting for a response to the case.

      - `type: "open"`

    - `BetaComplianceReviewCaseClosed object`

      Anthropic has stopped waiting for a response. A closed case stays closed.

      - `type: "closed"`

      - `reason: BetaComplianceReviewCaseCloseReason`

        Why the case closed. It doesn't change afterwards.

        - `type: "responded" or "window_ended" or "ended_by_anthropic"`

          `responded` means that Anthropic recorded a response. `window_ended` means that the time to respond ended with no response. `ended_by_anthropic` means that Anthropic ended the case before that time was over. New values can appear, so accept a value that you don't know.

          - `"responded"`

          - `"window_ended"`

          - `"ended_by_anthropic"`

  - `transcripts: array of BetaComplianceReviewTranscript`

    The flagged messages. There is at least one, and the list isn't paginated.

    - `item_id: string`

      The ID of the flagged message.

    - `user_profile_id: string or null`

      The ID of the user profile that the message belongs to. Null when the message belongs to none, or when the profile can no longer be looked up.

  - `updated_at: string`

    When the case last changed. It changes when Anthropic sends the case, when the case closes, and when Anthropic sends a notice about the case.

    format: date-time

  - `workspace_id: string or null`

    The ID of the workspace that sent the flagged messages (`wrkspc_...`). Null when the messages have no workspace, and it can be null for the default workspace.

  - `enforcement_action: BetaComplianceReviewEnforcementAction or null`

    **Deprecated**: Use `enforcement_actions` instead. It also lists warnings and bans.

    The case's refusal. Null when no refusal applied to the case. This field never has another type.

    - `BetaComplianceReviewRefusalAction object`

      At least one listed message ended in a refusal.

### Beta Compliance Review Case Action

- `BetaComplianceReviewCaseAction = BetaComplianceReviewRefusalAction or BetaComplianceReviewWarningLetterAction or BetaComplianceReviewOrganizationBannedAction`

  An action that Anthropic took on the flagged traffic or because of the case. New types can appear, so accept a type that you don't know.

  - `BetaComplianceReviewRefusalAction object`

    At least one listed message ended in a refusal.

    - `type: "refusal"`

  - `BetaComplianceReviewWarningLetterAction object`

    Anthropic emailed the organization a warning.

    - `type: "warning_letter"`

  - `BetaComplianceReviewOrganizationBannedAction object`

    Anthropic suspended the whole organization.

    - `type: "organization_banned"`

### Beta Compliance Review Case Close Reason

- `BetaComplianceReviewCaseCloseReason object`

  Why a review case closed.

  - `type: "responded" or "window_ended" or "ended_by_anthropic"`

    `responded` means that Anthropic recorded a response. `window_ended` means that the time to respond ended with no response. `ended_by_anthropic` means that Anthropic ended the case before that time was over. New values can appear, so accept a value that you don't know.

    - `"responded"`

    - `"window_ended"`

    - `"ended_by_anthropic"`

### Beta Compliance Review Case Closed

- `BetaComplianceReviewCaseClosed object`

  Anthropic has stopped waiting for a response. A closed case stays closed.

  - `type: "closed"`

  - `reason: BetaComplianceReviewCaseCloseReason`

    Why the case closed. It doesn't change afterwards.

    - `type: "responded" or "window_ended" or "ended_by_anthropic"`

      `responded` means that Anthropic recorded a response. `window_ended` means that the time to respond ended with no response. `ended_by_anthropic` means that Anthropic ended the case before that time was over. New values can appear, so accept a value that you don't know.

      - `"responded"`

      - `"window_ended"`

      - `"ended_by_anthropic"`

### Beta Compliance Review Case Open

- `BetaComplianceReviewCaseOpen object`

  Anthropic is waiting for a response to the case.

  - `type: "open"`

### Beta Compliance Review Case Order By

- `BetaComplianceReviewCaseOrderBy = "created_at" or "updated_at"`

  The field that a list of review cases is sorted by: `created_at` or `updated_at`.

  - `"created_at"`

    Sort by when Anthropic sent the case.

  - `"updated_at"`

    Sort by when the case last changed.

### Beta Compliance Review Case Status

- `BetaComplianceReviewCaseStatus = BetaComplianceReviewCaseOpen or BetaComplianceReviewCaseClosed`

  The status of a review case.

  - `BetaComplianceReviewCaseOpen object`

    Anthropic is waiting for a response to the case.

    - `type: "open"`

  - `BetaComplianceReviewCaseClosed object`

    Anthropic has stopped waiting for a response. A closed case stays closed.

    - `type: "closed"`

    - `reason: BetaComplianceReviewCaseCloseReason`

      Why the case closed. It doesn't change afterwards.

      - `type: "responded" or "window_ended" or "ended_by_anthropic"`

        `responded` means that Anthropic recorded a response. `window_ended` means that the time to respond ended with no response. `ended_by_anthropic` means that Anthropic ended the case before that time was over. New values can appear, so accept a value that you don't know.

        - `"responded"`

        - `"window_ended"`

        - `"ended_by_anthropic"`

### Beta Compliance Review Case Status Filter

- `BetaComplianceReviewCaseStatusFilter = "open" or "closed"`

  A review case status to filter by: `open` or `closed`.

  - `"open"`

    Cases that Anthropic is waiting for a response to.

  - `"closed"`

    Cases that Anthropic has stopped waiting on.

### Beta Compliance Review Determination

- `BetaComplianceReviewDetermination = "violation" or "no_violation"`

  A conclusion on flagged messages: `violation` or `no_violation`.

  - `"violation"`

    The messages violated a policy.

  - `"no_violation"`

    The messages violated no policy.

### Beta Compliance Review Enforcement Action

- `BetaComplianceReviewEnforcementAction = BetaComplianceReviewRefusalAction`

  An action that Anthropic took on the flagged traffic. New types can appear, so accept a type that you don't know.

  - `BetaComplianceReviewRefusalAction object`

    At least one listed message ended in a refusal.

    - `type: "refusal"`

### Beta Compliance Review Organization Banned Action

- `BetaComplianceReviewOrganizationBannedAction object`

  Anthropic suspended the whole organization.

  - `type: "organization_banned"`

### Beta Compliance Review Policy Category

- `BetaComplianceReviewPolicyCategory = "cyber" or "bio" or "chem" or 16 more`

  Anthropic's label for why messages were flagged. `radnuc` is radiological or nuclear weapons, `cgw` is conventional weapons, `mgw` is military-grade weapons systems, `io` is influence operations, and `frontier_llm` is use of the model to accelerate frontier AI research and development in restricted ways. `benign` means reviewed and found within acceptable use, and `undetermined` means that the reviewed records do not support a category judgment. New values can appear, so accept a value that you don't know.

  - `"cyber"`

  - `"bio"`

  - `"chem"`

  - `"radnuc"`

  - `"cgw"`

  - `"mgw"`

  - `"io"`

  - `"fraud"`

  - `"violent_extremism"`

  - `"surveillance"`

  - `"human_exploitation"`

  - `"self_harm"`

  - `"adult_content"`

  - `"reasoning_extraction"`

  - `"frontier_llm"`

  - `"compromised_key"`

  - `"benign"`

  - `"other"`

  - `"undetermined"`

### Beta Compliance Review Refusal Action

- `BetaComplianceReviewRefusalAction object`

  At least one listed message ended in a refusal.

  - `type: "refusal"`

### Beta Compliance Review Transcript

- `BetaComplianceReviewTranscript object`

  One flagged message of a review case.

  - `item_id: string`

    The ID of the flagged message.

  - `user_profile_id: string or null`

    The ID of the user profile that the message belongs to. Null when the message belongs to none, or when the profile can no longer be looked up.

### Beta Compliance Review Verdict Param

- `BetaComplianceReviewVerdictParam object`

  Your conclusion on one message of a review case.

  - `determination: BetaComplianceReviewDetermination`

    Your conclusion on this message.

    - `"violation"`

      The messages violated a policy.

    - `"no_violation"`

      The messages violated no policy.

  - `item_id: string`

    The `item_id` of one of the case's `transcripts`.

  - `policy_category: optional BetaComplianceReviewViolatedPolicyCategory or null`

    The policy category that this message violated, from the values that the request's `policy_categories` accepts. Optional with `violation`. Leave it out with `no_violation`.

    - `"cyber"`

    - `"bio"`

    - `"chem"`

    - `"radnuc"`

    - `"cgw"`

    - `"mgw"`

    - `"io"`

    - `"fraud"`

    - `"violent_extremism"`

    - `"surveillance"`

    - `"human_exploitation"`

    - `"self_harm"`

    - `"adult_content"`

    - `"reasoning_extraction"`

    - `"frontier_llm"`

    - `"compromised_key"`

    - `"other"`

### Beta Compliance Review Violated Policy Category

- `BetaComplianceReviewViolatedPolicyCategory = "cyber" or "bio" or "chem" or 14 more`

  A policy category that you can report as violated. `radnuc` is radiological or nuclear weapons, `cgw` is conventional weapons, `mgw` is military-grade weapons systems, `io` is influence operations, and `frontier_llm` is use of the model to accelerate frontier AI research and development in restricted ways.

  - `"cyber"`

  - `"bio"`

  - `"chem"`

  - `"radnuc"`

  - `"cgw"`

  - `"mgw"`

  - `"io"`

  - `"fraud"`

  - `"violent_extremism"`

  - `"surveillance"`

  - `"human_exploitation"`

  - `"self_harm"`

  - `"adult_content"`

  - `"reasoning_extraction"`

  - `"frontier_llm"`

  - `"compromised_key"`

  - `"other"`

### Beta Compliance Review Warning Letter Action

- `BetaComplianceReviewWarningLetterAction object`

  Anthropic emailed the organization a warning.

  - `type: "warning_letter"`