---
title: Certificates
url: https://platform.claude.com/docs/en/api/beta/tunnels/certificates
---

# Certificates

## Create Tunnel Certificate

**POST** `/v1/tunnels/{tunnel_id}/certificates`

The Tunnels API is in research preview. It requires the `anthropic-beta: mcp-tunnels-2026-06-22` header and may change without a deprecation period. It supersedes the Admin API endpoints at `/v1/organizations/tunnels`, which remain available during a migration window.

Registers a public CA certificate on a tunnel. Anthropic verifies the gateway's server certificate against this CA when it terminates the inner TLS session. A tunnel holds at most two non-archived certificates.

### Path parameters

- `tunnel_id: string`

  ID of the tunnel (`tnl_...`).

### Headers

- `"anthropic-version": optional string`

  The version of the Claude API you want to use.

  Read more about versioning and our version history [here](https://platform.claude.com/docs/en/api/versioning?sdk=http).

- `"anthropic-beta": optional array of AnthropicBeta`

  This endpoint is in beta: requests must send `mcp-tunnels-2026-06-22` in this header.

  - `string`

  - `"computer-use-2024-10-22"`

  - `"computer-use-2025-01-24"`

  - `"output-128k-2025-02-19"`

  - `"mcp-client-2025-04-04"`

  - `"mcp-client-2025-11-20"`

  - `"dev-full-thinking-2025-05-14"`

  - `"interleaved-thinking-2025-05-14"`

  - `"code-execution-2025-05-22"`

  - `"context-1m-2025-08-07"`

  - `"context-management-2025-06-27"`

  - `"model-context-window-exceeded-2025-08-26"`

  - `"fast-mode-2026-02-01"`

  - `"output-300k-2026-03-24"`

  - `"user-profiles-2026-03-24"`

  - `"user-profiles-2026-08-18"`

  - `"user-profiles-2026-09-04"`

  - `"advisor-tool-2026-03-01"`

  - `"managed-agents-2026-04-01"`

  - `"dreaming-2026-04-21"`

  - `"thinking-token-count-2026-05-13"`

  - `"server-side-fallback-2026-06-01"`

  - `"server-side-fallback-2026-07-01"`

  - `"fallback-credit-2026-06-01"`

  - `"fallback-credit-2026-07-01"`

  - `"agent-memory-2026-07-22"`

  - `"mid-conversation-tool-changes-2026-07-01"`

  - `"compact-2026-01-12"`

  - `"computer-use-2025-11-24"`

  - `"mcp-tunnels-2026-06-22"`

  - `"structured-outputs-2025-11-13"`

  - `"task-budgets-2026-03-13"`

  - `"thinking-display-updates-2026-08-18"`

  - `"mid-conversation-output-config-2026-07-01"`

  - `"thinking-binding-controls-2026-08-01"`

  - `"mid-conversation-system-clear-at-2026-08-21"`

  - `"compact-2026-09-04"`

  - `"inline-tools-2026-09-15"`

  - `"mcp-client-2026-09-15"`

  - `"ce-plugins-2026-09-01"`

  - `"spend-limit-reads-2026-09-26"`

  - `"telemetry-destinations-2026-08-11"`

  - `"webhooks-2026-10-07"`

  - `"admin-user-sign-out-2026-10-08"`

  - `"message-threads-2026-08-12"`

  - `"analytics-usage-cost-2026-08-24"`

  - `"experimental-claude-tag-2026-10-21"`

  - `"admin-ip-allowlist-2026-10-22"`

  - `"ce-claude-code-managed-settings-2026-10-06"`

  - `"ce-connectors-2026-09-16"`

  - `"ce-project-tags-2026-10-09"`

  - `"efs-2026-10-01"`

  - `"google-managed-data-controls-2026-09-01"`

  - `"mcp-client-2026-11-21"`

  - `"platform-efs-attestation-2026-11-05"`

  - `"resumption-2026-10-08"`

  - `"thinking-display-titles-2026-12-01"`

  - `"user-profiles-billing-2026-10-01"`

- `"anthropic-workspace-id": optional string`

  Optional header to select the Workspace for this request. The value is a Workspace ID (for example, `wrkspc_011CZkZaBF1tNoB5wlCeusgy`).

  Only needed for credentials that can act on more than one Workspace. A credential that belongs to a specific Workspace may omit it; if sent, it must match that Workspace.

### Body parameters

- `ca_certificate_pem: string`

  PEM-encoded X.509 CA certificate. Must contain exactly one certificate and no private-key material. Maximum 8KB.

  maxLength: 8192

### Returns

- `BetaTunnelCertificate object`

  A CA certificate attached to a tunnel.

  - `type: "tunnel_certificate"`

  - `id: string`

    Unique identifier for the certificate, prefixed with `tcrt_`.

  - `archived_at: string or null`

    RFC 3339 datetime string indicating when the certificate was archived. Null if it is still in the trusted set.

    format: date-time

  - `created_at: string`

    RFC 3339 datetime string indicating when the certificate was registered.

    format: date-time

  - `expires_at: string or null`

    RFC 3339 datetime string indicating when the certificate expires, or `null` if it does not expire.

    format: date-time

  - `fingerprint: string`

    Lowercase hex SHA-256 fingerprint of the certificate's DER encoding.

  - `tunnel_id: string`

    ID of the tunnel the certificate is registered against.

### Example

```bash
curl https://api.anthropic.com/v1/tunnels/$TUNNEL_ID/certificates \
    -H 'Content-Type: application/json' \
    -H 'anthropic-version: 2026-10-21' \
    -H 'anthropic-beta: mcp-tunnels-2026-06-22' \
    -H "Authorization: Bearer $ANTHROPIC_API_KEY" \
    -d '{
          "ca_certificate_pem": "ca_certificate_pem"
        }'
```

#### Response (200)

```json
{
  "id": "id",
  "archived_at": "2019-12-27T18:11:19.117Z",
  "created_at": "2019-12-27T18:11:19.117Z",
  "expires_at": "2019-12-27T18:11:19.117Z",
  "fingerprint": "fingerprint",
  "tunnel_id": "tunnel_id",
  "type": "tunnel_certificate"
}
```

## Get Tunnel Certificate

**GET** `/v1/tunnels/{tunnel_id}/certificates/{certificate_id}`

The Tunnels API is in research preview. It requires the `anthropic-beta: mcp-tunnels-2026-06-22` header and may change without a deprecation period. It supersedes the Admin API endpoints at `/v1/organizations/tunnels`, which remain available during a migration window.

Fetches a tunnel certificate by ID.

### Path parameters

- `tunnel_id: string`

  ID of the tunnel (`tnl_...`).

- `certificate_id: string`

  ID of the certificate (`tcrt_...`).

### Headers

- `"anthropic-version": optional string`

  The version of the Claude API you want to use.

  Read more about versioning and our version history [here](https://platform.claude.com/docs/en/api/versioning?sdk=http).

- `"anthropic-beta": optional array of AnthropicBeta`

  This endpoint is in beta: requests must send `mcp-tunnels-2026-06-22` in this header.

  - `string`

  - `"computer-use-2024-10-22"`

  - `"computer-use-2025-01-24"`

  - `"output-128k-2025-02-19"`

  - `"mcp-client-2025-04-04"`

  - `"mcp-client-2025-11-20"`

  - `"dev-full-thinking-2025-05-14"`

  - `"interleaved-thinking-2025-05-14"`

  - `"code-execution-2025-05-22"`

  - `"context-1m-2025-08-07"`

  - `"context-management-2025-06-27"`

  - `"model-context-window-exceeded-2025-08-26"`

  - `"fast-mode-2026-02-01"`

  - `"output-300k-2026-03-24"`

  - `"user-profiles-2026-03-24"`

  - `"user-profiles-2026-08-18"`

  - `"user-profiles-2026-09-04"`

  - `"advisor-tool-2026-03-01"`

  - `"managed-agents-2026-04-01"`

  - `"dreaming-2026-04-21"`

  - `"thinking-token-count-2026-05-13"`

  - `"server-side-fallback-2026-06-01"`

  - `"server-side-fallback-2026-07-01"`

  - `"fallback-credit-2026-06-01"`

  - `"fallback-credit-2026-07-01"`

  - `"agent-memory-2026-07-22"`

  - `"mid-conversation-tool-changes-2026-07-01"`

  - `"compact-2026-01-12"`

  - `"computer-use-2025-11-24"`

  - `"mcp-tunnels-2026-06-22"`

  - `"structured-outputs-2025-11-13"`

  - `"task-budgets-2026-03-13"`

  - `"thinking-display-updates-2026-08-18"`

  - `"mid-conversation-output-config-2026-07-01"`

  - `"thinking-binding-controls-2026-08-01"`

  - `"mid-conversation-system-clear-at-2026-08-21"`

  - `"compact-2026-09-04"`

  - `"inline-tools-2026-09-15"`

  - `"mcp-client-2026-09-15"`

  - `"ce-plugins-2026-09-01"`

  - `"spend-limit-reads-2026-09-26"`

  - `"telemetry-destinations-2026-08-11"`

  - `"webhooks-2026-10-07"`

  - `"admin-user-sign-out-2026-10-08"`

  - `"message-threads-2026-08-12"`

  - `"analytics-usage-cost-2026-08-24"`

  - `"experimental-claude-tag-2026-10-21"`

  - `"admin-ip-allowlist-2026-10-22"`

  - `"ce-claude-code-managed-settings-2026-10-06"`

  - `"ce-connectors-2026-09-16"`

  - `"ce-project-tags-2026-10-09"`

  - `"efs-2026-10-01"`

  - `"google-managed-data-controls-2026-09-01"`

  - `"mcp-client-2026-11-21"`

  - `"platform-efs-attestation-2026-11-05"`

  - `"resumption-2026-10-08"`

  - `"thinking-display-titles-2026-12-01"`

  - `"user-profiles-billing-2026-10-01"`

- `"anthropic-workspace-id": optional string`

  Optional header to select the Workspace for this request. The value is a Workspace ID (for example, `wrkspc_011CZkZaBF1tNoB5wlCeusgy`).

  Only needed for credentials that can act on more than one Workspace. A credential that belongs to a specific Workspace may omit it; if sent, it must match that Workspace.

### Returns

- `BetaTunnelCertificate object`

  A CA certificate attached to a tunnel.

  - `type: "tunnel_certificate"`

  - `id: string`

    Unique identifier for the certificate, prefixed with `tcrt_`.

  - `archived_at: string or null`

    RFC 3339 datetime string indicating when the certificate was archived. Null if it is still in the trusted set.

    format: date-time

  - `created_at: string`

    RFC 3339 datetime string indicating when the certificate was registered.

    format: date-time

  - `expires_at: string or null`

    RFC 3339 datetime string indicating when the certificate expires, or `null` if it does not expire.

    format: date-time

  - `fingerprint: string`

    Lowercase hex SHA-256 fingerprint of the certificate's DER encoding.

  - `tunnel_id: string`

    ID of the tunnel the certificate is registered against.

### Example

```bash
curl https://api.anthropic.com/v1/tunnels/$TUNNEL_ID/certificates/$CERTIFICATE_ID \
    -H 'anthropic-version: 2026-10-21' \
    -H 'anthropic-beta: mcp-tunnels-2026-06-22' \
    -H "Authorization: Bearer $ANTHROPIC_API_KEY"
```

#### Response (200)

```json
{
  "id": "id",
  "archived_at": "2019-12-27T18:11:19.117Z",
  "created_at": "2019-12-27T18:11:19.117Z",
  "expires_at": "2019-12-27T18:11:19.117Z",
  "fingerprint": "fingerprint",
  "tunnel_id": "tunnel_id",
  "type": "tunnel_certificate"
}
```

## List Tunnel Certificates

**GET** `/v1/tunnels/{tunnel_id}/certificates`

The Tunnels API is in research preview. It requires the `anthropic-beta: mcp-tunnels-2026-06-22` header and may change without a deprecation period. It supersedes the Admin API endpoints at `/v1/organizations/tunnels`, which remain available during a migration window.

Lists the certificates registered on a tunnel. Archived certificates are excluded unless include_archived is set.

### Path parameters

- `tunnel_id: string`

  ID of the tunnel (`tnl_...`).

### Query parameters

- `include_archived: optional boolean`

  Whether to include archived certificates in the results. Defaults to false.

- `limit: optional number`

  Maximum number of certificates to return per page. Defaults to 20, maximum 1000.

  format: int32, maximum: 1000

- `page: optional string`

  Opaque pagination cursor from a previous `list_tunnel_certificates` response.

### Headers

- `"anthropic-version": optional string`

  The version of the Claude API you want to use.

  Read more about versioning and our version history [here](https://platform.claude.com/docs/en/api/versioning?sdk=http).

- `"anthropic-beta": optional array of AnthropicBeta`

  This endpoint is in beta: requests must send `mcp-tunnels-2026-06-22` in this header.

  - `string`

  - `"computer-use-2024-10-22"`

  - `"computer-use-2025-01-24"`

  - `"output-128k-2025-02-19"`

  - `"mcp-client-2025-04-04"`

  - `"mcp-client-2025-11-20"`

  - `"dev-full-thinking-2025-05-14"`

  - `"interleaved-thinking-2025-05-14"`

  - `"code-execution-2025-05-22"`

  - `"context-1m-2025-08-07"`

  - `"context-management-2025-06-27"`

  - `"model-context-window-exceeded-2025-08-26"`

  - `"fast-mode-2026-02-01"`

  - `"output-300k-2026-03-24"`

  - `"user-profiles-2026-03-24"`

  - `"user-profiles-2026-08-18"`

  - `"user-profiles-2026-09-04"`

  - `"advisor-tool-2026-03-01"`

  - `"managed-agents-2026-04-01"`

  - `"dreaming-2026-04-21"`

  - `"thinking-token-count-2026-05-13"`

  - `"server-side-fallback-2026-06-01"`

  - `"server-side-fallback-2026-07-01"`

  - `"fallback-credit-2026-06-01"`

  - `"fallback-credit-2026-07-01"`

  - `"agent-memory-2026-07-22"`

  - `"mid-conversation-tool-changes-2026-07-01"`

  - `"compact-2026-01-12"`

  - `"computer-use-2025-11-24"`

  - `"mcp-tunnels-2026-06-22"`

  - `"structured-outputs-2025-11-13"`

  - `"task-budgets-2026-03-13"`

  - `"thinking-display-updates-2026-08-18"`

  - `"mid-conversation-output-config-2026-07-01"`

  - `"thinking-binding-controls-2026-08-01"`

  - `"mid-conversation-system-clear-at-2026-08-21"`

  - `"compact-2026-09-04"`

  - `"inline-tools-2026-09-15"`

  - `"mcp-client-2026-09-15"`

  - `"ce-plugins-2026-09-01"`

  - `"spend-limit-reads-2026-09-26"`

  - `"telemetry-destinations-2026-08-11"`

  - `"webhooks-2026-10-07"`

  - `"admin-user-sign-out-2026-10-08"`

  - `"message-threads-2026-08-12"`

  - `"analytics-usage-cost-2026-08-24"`

  - `"experimental-claude-tag-2026-10-21"`

  - `"admin-ip-allowlist-2026-10-22"`

  - `"ce-claude-code-managed-settings-2026-10-06"`

  - `"ce-connectors-2026-09-16"`

  - `"ce-project-tags-2026-10-09"`

  - `"efs-2026-10-01"`

  - `"google-managed-data-controls-2026-09-01"`

  - `"mcp-client-2026-11-21"`

  - `"platform-efs-attestation-2026-11-05"`

  - `"resumption-2026-10-08"`

  - `"thinking-display-titles-2026-12-01"`

  - `"user-profiles-billing-2026-10-01"`

- `"anthropic-workspace-id": optional string`

  Optional header to select the Workspace for this request. The value is a Workspace ID (for example, `wrkspc_011CZkZaBF1tNoB5wlCeusgy`).

  Only needed for credentials that can act on more than one Workspace. A credential that belongs to a specific Workspace may omit it; if sent, it must match that Workspace.

### Returns

- `data: array of BetaTunnelCertificate`

  List of certificates, ordered by created_at descending.

  - `type: "tunnel_certificate"`

  - `id: string`

    Unique identifier for the certificate, prefixed with `tcrt_`.

  - `archived_at: string or null`

    RFC 3339 datetime string indicating when the certificate was archived. Null if it is still in the trusted set.

    format: date-time

  - `created_at: string`

    RFC 3339 datetime string indicating when the certificate was registered.

    format: date-time

  - `expires_at: string or null`

    RFC 3339 datetime string indicating when the certificate expires, or `null` if it does not expire.

    format: date-time

  - `fingerprint: string`

    Lowercase hex SHA-256 fingerprint of the certificate's DER encoding.

  - `tunnel_id: string`

    ID of the tunnel the certificate is registered against.

- `next_page: string or null`

  Pagination cursor for the next page, or null if no more results.

### Example

```bash
curl https://api.anthropic.com/v1/tunnels/$TUNNEL_ID/certificates \
    -H 'anthropic-version: 2026-10-21' \
    -H 'anthropic-beta: mcp-tunnels-2026-06-22' \
    -H "Authorization: Bearer $ANTHROPIC_API_KEY"
```

#### Response (200)

```json
{
  "data": [
    {
      "id": "id",
      "archived_at": "2019-12-27T18:11:19.117Z",
      "created_at": "2019-12-27T18:11:19.117Z",
      "expires_at": "2019-12-27T18:11:19.117Z",
      "fingerprint": "fingerprint",
      "tunnel_id": "tunnel_id",
      "type": "tunnel_certificate"
    }
  ],
  "next_page": "next_page"
}
```

## Archive Tunnel Certificate

**POST** `/v1/tunnels/{tunnel_id}/certificates/{certificate_id}/archive`

The Tunnels API is in research preview. It requires the `anthropic-beta: mcp-tunnels-2026-06-22` header and may change without a deprecation period. It supersedes the Admin API endpoints at `/v1/organizations/tunnels`, which remain available during a migration window.

Archives a tunnel certificate, removing it from the set Anthropic trusts for the tunnel. The certificate record is retained. Archiving the last non-archived certificate is permitted; the tunnel rejects MCP traffic until a new certificate is added.

### Path parameters

- `tunnel_id: string`

  ID of the tunnel (`tnl_...`).

- `certificate_id: string`

  ID of the certificate to archive (`tcrt_...`).

### Headers

- `"anthropic-version": optional string`

  The version of the Claude API you want to use.

  Read more about versioning and our version history [here](https://platform.claude.com/docs/en/api/versioning?sdk=http).

- `"anthropic-beta": optional array of AnthropicBeta`

  This endpoint is in beta: requests must send `mcp-tunnels-2026-06-22` in this header.

  - `string`

  - `"computer-use-2024-10-22"`

  - `"computer-use-2025-01-24"`

  - `"output-128k-2025-02-19"`

  - `"mcp-client-2025-04-04"`

  - `"mcp-client-2025-11-20"`

  - `"dev-full-thinking-2025-05-14"`

  - `"interleaved-thinking-2025-05-14"`

  - `"code-execution-2025-05-22"`

  - `"context-1m-2025-08-07"`

  - `"context-management-2025-06-27"`

  - `"model-context-window-exceeded-2025-08-26"`

  - `"fast-mode-2026-02-01"`

  - `"output-300k-2026-03-24"`

  - `"user-profiles-2026-03-24"`

  - `"user-profiles-2026-08-18"`

  - `"user-profiles-2026-09-04"`

  - `"advisor-tool-2026-03-01"`

  - `"managed-agents-2026-04-01"`

  - `"dreaming-2026-04-21"`

  - `"thinking-token-count-2026-05-13"`

  - `"server-side-fallback-2026-06-01"`

  - `"server-side-fallback-2026-07-01"`

  - `"fallback-credit-2026-06-01"`

  - `"fallback-credit-2026-07-01"`

  - `"agent-memory-2026-07-22"`

  - `"mid-conversation-tool-changes-2026-07-01"`

  - `"compact-2026-01-12"`

  - `"computer-use-2025-11-24"`

  - `"mcp-tunnels-2026-06-22"`

  - `"structured-outputs-2025-11-13"`

  - `"task-budgets-2026-03-13"`

  - `"thinking-display-updates-2026-08-18"`

  - `"mid-conversation-output-config-2026-07-01"`

  - `"thinking-binding-controls-2026-08-01"`

  - `"mid-conversation-system-clear-at-2026-08-21"`

  - `"compact-2026-09-04"`

  - `"inline-tools-2026-09-15"`

  - `"mcp-client-2026-09-15"`

  - `"ce-plugins-2026-09-01"`

  - `"spend-limit-reads-2026-09-26"`

  - `"telemetry-destinations-2026-08-11"`

  - `"webhooks-2026-10-07"`

  - `"admin-user-sign-out-2026-10-08"`

  - `"message-threads-2026-08-12"`

  - `"analytics-usage-cost-2026-08-24"`

  - `"experimental-claude-tag-2026-10-21"`

  - `"admin-ip-allowlist-2026-10-22"`

  - `"ce-claude-code-managed-settings-2026-10-06"`

  - `"ce-connectors-2026-09-16"`

  - `"ce-project-tags-2026-10-09"`

  - `"efs-2026-10-01"`

  - `"google-managed-data-controls-2026-09-01"`

  - `"mcp-client-2026-11-21"`

  - `"platform-efs-attestation-2026-11-05"`

  - `"resumption-2026-10-08"`

  - `"thinking-display-titles-2026-12-01"`

  - `"user-profiles-billing-2026-10-01"`

- `"anthropic-workspace-id": optional string`

  Optional header to select the Workspace for this request. The value is a Workspace ID (for example, `wrkspc_011CZkZaBF1tNoB5wlCeusgy`).

  Only needed for credentials that can act on more than one Workspace. A credential that belongs to a specific Workspace may omit it; if sent, it must match that Workspace.

### Returns

- `BetaTunnelCertificate object`

  A CA certificate attached to a tunnel.

  - `type: "tunnel_certificate"`

  - `id: string`

    Unique identifier for the certificate, prefixed with `tcrt_`.

  - `archived_at: string or null`

    RFC 3339 datetime string indicating when the certificate was archived. Null if it is still in the trusted set.

    format: date-time

  - `created_at: string`

    RFC 3339 datetime string indicating when the certificate was registered.

    format: date-time

  - `expires_at: string or null`

    RFC 3339 datetime string indicating when the certificate expires, or `null` if it does not expire.

    format: date-time

  - `fingerprint: string`

    Lowercase hex SHA-256 fingerprint of the certificate's DER encoding.

  - `tunnel_id: string`

    ID of the tunnel the certificate is registered against.

### Example

```bash
curl https://api.anthropic.com/v1/tunnels/$TUNNEL_ID/certificates/$CERTIFICATE_ID/archive \
    -X POST \
    -H 'Content-Length: 0' \
    -H 'anthropic-version: 2026-10-21' \
    -H 'anthropic-beta: mcp-tunnels-2026-06-22' \
    -H "Authorization: Bearer $ANTHROPIC_API_KEY"
```

#### Response (200)

```json
{
  "id": "id",
  "archived_at": "2019-12-27T18:11:19.117Z",
  "created_at": "2019-12-27T18:11:19.117Z",
  "expires_at": "2019-12-27T18:11:19.117Z",
  "fingerprint": "fingerprint",
  "tunnel_id": "tunnel_id",
  "type": "tunnel_certificate"
}
```

## Domain types

### Beta Tunnel Certificate

- `BetaTunnelCertificate object`

  A CA certificate attached to a tunnel.

  - `type: "tunnel_certificate"`

  - `id: string`

    Unique identifier for the certificate, prefixed with `tcrt_`.

  - `archived_at: string or null`

    RFC 3339 datetime string indicating when the certificate was archived. Null if it is still in the trusted set.

    format: date-time

  - `created_at: string`

    RFC 3339 datetime string indicating when the certificate was registered.

    format: date-time

  - `expires_at: string or null`

    RFC 3339 datetime string indicating when the certificate expires, or `null` if it does not expire.

    format: date-time

  - `fingerprint: string`

    Lowercase hex SHA-256 fingerprint of the certificate's DER encoding.

  - `tunnel_id: string`

    ID of the tunnel the certificate is registered against.