---
title: Chat
url: https://platform.claude.com/docs/en/api/beta/organization/analytics/apps/chat
---

# Chat

## Chat › Projects

### Get Chat Project Usage

**GET** `/v1/organizations/analytics/apps/chat/projects`

Get per-project activity for a given day, with cursor-based pagination.

Returns activity metrics for each project in the organization, sorted by
project ID. Use `group_by[]` to break projects out per member or per RBAC
group, and `filter[]` to scope results; the parameter descriptions list the
supported dimensions. Available to organizations on a Claude Enterprise
plan. Requires an API key with the `read:analytics` scope.

#### Query parameters

- `date: optional string`

  UTC date in YYYY-MM-DD format. The day to get project activity for. Data is typically available with a 1-day lag (varies by query; the error for a too-recent date names the latest available day) and may be revised by a few percent over the following days. No earlier than 2026-01-01.

  format: date

- `ending_date: optional string`

  UTC date in YYYY-MM-DD format. End of the date range (exclusive); only valid with `starting_date`. Data is typically available with a 1-day lag (varies by query; the error for a too-recent date names the latest available day), so this can be at most today — which is also the default when omitted, resolved once when the first page is served and reused for the rest of the pagination sequence. At most 366 days after `starting_date`.

  format: date

- `"filter[]": optional array of string`

  Filters as `dimension:value`, e.g. `filter[]=rbac_group_id:{id}`. Repeat the param for OR within a dimension and across dimensions for AND. Supported dimensions on this endpoint: `project_id`, `rbac_group_id`, `user_id`. Value forms: `project_id` takes a tagged project id (`claude_proj_...`); `rbac_group_id` takes the tagged id (`rbac_group_...`, as emitted in responses and by the spend-limits API) or a bare group UUID, and matches users who held the group at any point during each covered UTC day (time-of-usage attribution); `user_id` takes a tagged user id (`user_...`), as emitted in responses. An unsupported dimension returns 400. At most 100 entries.

  maxItems: 100

- `"group_by[]": optional array of BetaAnalyticsProjectGroupBy`

  Dimensions to break results out by (e.g. `group_by[]=user_id`). Supported on this endpoint: `rbac_group_id`, `user_id`. Grouped rows carry the requested dimension values as additional fields and paginate like ungrouped responses via `next_page`; an unsupported dimension returns 400. `rbac_group_id` attributes a user to every group they held at any point during each covered UTC day, so grouped rows are not an exclusive partition and can sum above org-level totals. At most 100 entries.

  maxItems: 100

  - `"rbac_group_id"`

  - `"user_id"`

- `limit: optional number`

  Number of results per page (1-1000, default 100).

  minimum: 1, maximum: 1000

- `order: optional BetaAnalyticsOrder`

  Sort direction: `asc` or `desc`. Defaults to `asc` for the endpoint's sort column and to `desc` when `order_by` names a metric (a top-N ranking). Applies to `order_by`, or to the endpoint's default sort field when `order_by` is omitted.

  - `"asc"`

  - `"desc"`

- `order_by: optional string`

  Sort field. Supported on this endpoint: `project_id`. An unsupported value returns 400. The default is `project_id`. Sending it, or `order` without `order_by`, returns 400 if the request also has `group_by[]` or a filter on `rbac_group_id` or `user_id`.

- `page: optional string`

  Opaque cursor from a previous response's `next_page` field.

- `starting_date: optional string`

  UTC date in YYYY-MM-DD format. Start of a date range (inclusive). Enables rollup mode: one row per entity aggregated over the whole range — addable counters are summed across days, and a distinct count is never summed where summing could double-count (a field's range value is recomputed exactly over the window, approximate with typical error under 2%, null, or — for the creation-event counts, whose per-day values cannot overlap — a per-day sum that is itself exact; each field's own description says which). Use either `date` or `starting_date`, not both. Data is typically available with a 1-day lag (varies by query; the error for a too-recent date names the latest available day) and may be revised by a few percent over the following days. No earlier than 2026-01-01.

  format: date

#### Headers

- `"anthropic-version": optional string`

  The version of the Claude API you want to use.

  Read more about versioning and our version history [here](https://platform.claude.com/docs/en/api/versioning?sdk=http).

#### Returns

- `data: array of BetaAnalyticsProjectActivity`

  - `created_at: string or null`

    Project creation timestamp in RFC 3339 format. Null if the project was deleted before attribution was recorded.

    format: date-time

  - `created_by: BetaAnalyticsUser or null`

    User who created the project. Null if the project was deleted before attribution was recorded, or if the creator's account no longer exists.

    - `type: "user"`

      Object type. Always `user`.

      default: user

    - `id: string`

      Tagged user identifier (e.g. `user_...`)

    - `email_address: string`

      Email address of the user

  - `distinct_conversation_count: number or null`

    Number of distinct conversations in the project. Null on aggregated rows where a distinct count cannot be computed.

  - `distinct_user_count: number`

    Number of distinct users who used the project on the requested day, or, in date-range mode, over the requested window — recomputed as an exact distinct count over the window, never a sum of per-day values.

  - `message_count: number`

    Number of messages sent in the project on the requested day

  - `project_id: string`

    Tagged project identifier (e.g. `claude_proj_...`)

  - `project_name: string`

    Name of the project

  - `rbac_group_id: optional string or null`

    Tagged RBAC group identifier (`rbac_group_...`), matching the spend-limits API spelling. Present only when the request grouped by `rbac_group_id`.

  - `rbac_group_name: optional string or null`

    Resolved RBAC group display name, alongside `rbac_group_id` when name resolution is available. Null if the group has been deleted or its name could not be resolved; `rbac_group_id` remains the stable key.

  - `user_id: optional string or null`

    Tagged user identifier (e.g. `user_...`). Present only when the request grouped by `user_id`.

- `next_page: string or null`

  Opaque cursor for the next page, or null if no more results

#### Example

```bash
curl https://api.anthropic.com/v1/organizations/analytics/apps/chat/projects \
    -H 'anthropic-version: 2026-10-21' \
    -H "Authorization: Bearer $ANTHROPIC_API_KEY"
```

##### Response (200)

```json
{
  "data": [
    {
      "created_at": "2019-12-27T18:11:19.117Z",
      "created_by": {
        "id": "id",
        "email_address": "email_address",
        "type": "user"
      },
      "distinct_conversation_count": 0,
      "distinct_user_count": 0,
      "message_count": 0,
      "project_id": "project_id",
      "project_name": "project_name",
      "rbac_group_id": "rbac_group_id",
      "rbac_group_name": "rbac_group_name",
      "user_id": "user_id"
    }
  ],
  "next_page": "next_page"
}
```