---
title: Claude Code
url: https://platform.claude.com/docs/en/api/beta/organization/claude_code
---

# Claude Code

## Claude Code › Managed Settings › Configuration

### Get Claude Code Managed Settings Configuration

**GET** `/v1/organizations/claude_code/managed_settings/configuration`

Retrieve the organization's Claude Code managed settings mode and RBAC Group order.

**Accepted credentials:** an organization-level Admin API key with the `read:claude_code_managed_settings` scope.

Every request must include the beta header `anthropic-beta: ce-claude-code-managed-settings-2026-10-06`. A request without it, or from an organization not enabled for this beta, returns `404`. The Claude Code Managed Settings API is in beta and is available to Claude Enterprise organizations only.

#### Headers

- `"anthropic-version": optional string`

  The version of the Claude API you want to use.

  Read more about versioning and our version history [here](https://platform.claude.com/docs/en/api/versioning?sdk=http).

- `"anthropic-beta": array of AnthropicBeta`

  This endpoint is in beta: requests must send `ce-claude-code-managed-settings-2026-10-06` in this header.

  - `string`

  - `"computer-use-2024-10-22"`

  - `"computer-use-2025-01-24"`

  - `"output-128k-2025-02-19"`

  - `"mcp-client-2025-04-04"`

  - `"mcp-client-2025-11-20"`

  - `"dev-full-thinking-2025-05-14"`

  - `"interleaved-thinking-2025-05-14"`

  - `"code-execution-2025-05-22"`

  - `"context-1m-2025-08-07"`

  - `"context-management-2025-06-27"`

  - `"model-context-window-exceeded-2025-08-26"`

  - `"fast-mode-2026-02-01"`

  - `"output-300k-2026-03-24"`

  - `"user-profiles-2026-03-24"`

  - `"user-profiles-2026-08-18"`

  - `"user-profiles-2026-09-04"`

  - `"advisor-tool-2026-03-01"`

  - `"managed-agents-2026-04-01"`

  - `"dreaming-2026-04-21"`

  - `"thinking-token-count-2026-05-13"`

  - `"server-side-fallback-2026-06-01"`

  - `"server-side-fallback-2026-07-01"`

  - `"fallback-credit-2026-06-01"`

  - `"fallback-credit-2026-07-01"`

  - `"agent-memory-2026-07-22"`

  - `"mid-conversation-tool-changes-2026-07-01"`

  - `"compact-2026-01-12"`

  - `"computer-use-2025-11-24"`

  - `"mcp-tunnels-2026-06-22"`

  - `"structured-outputs-2025-11-13"`

  - `"task-budgets-2026-03-13"`

  - `"thinking-display-updates-2026-08-18"`

  - `"mid-conversation-output-config-2026-07-01"`

  - `"thinking-binding-controls-2026-08-01"`

  - `"mid-conversation-system-clear-at-2026-08-21"`

  - `"compact-2026-09-04"`

  - `"inline-tools-2026-09-15"`

  - `"mcp-client-2026-09-15"`

  - `"ce-plugins-2026-09-01"`

  - `"spend-limit-reads-2026-09-26"`

  - `"telemetry-destinations-2026-08-11"`

  - `"webhooks-2026-10-07"`

  - `"admin-user-sign-out-2026-10-08"`

  - `"message-threads-2026-08-12"`

  - `"analytics-usage-cost-2026-08-24"`

  - `"experimental-claude-tag-2026-10-21"`

  - `"admin-ip-allowlist-2026-10-22"`

  - `"ce-claude-code-managed-settings-2026-10-06"`

  - `"ce-connectors-2026-09-16"`

  - `"ce-project-tags-2026-10-09"`

  - `"efs-2026-10-01"`

  - `"google-managed-data-controls-2026-09-01"`

  - `"mcp-client-2026-11-21"`

  - `"platform-efs-attestation-2026-11-05"`

  - `"resumption-2026-10-08"`

  - `"thinking-display-titles-2026-12-01"`

  - `"user-profiles-billing-2026-10-01"`

#### Returns

- `BetaClaudeCodeManagedSettingsConfiguration object`

  - `type: "claude_code_managed_settings_configuration"`

    Always `claude_code_managed_settings_configuration`.

    default: claude_code_managed_settings_configuration

  - `mode: BetaClaudeCodeManagedSettingsMode`

    How the organization serves managed settings. In `organization` mode every member receives the organization settings, which are set in claude.ai. In `rbac_groups` mode each member receives the settings of the first RBAC Group in `rbac_group_order` that they belong to. A member in none of them receives the default settings, or no settings if no default is set.

    - `BetaClaudeCodeManagedSettingsOrganizationMode object`

      - `type: "organization"`

        Always `organization`.

        default: organization

    - `BetaClaudeCodeManagedSettingsRBACGroupsMode object`

      - `type: "rbac_groups"`

        Always `rbac_groups`.

        default: rbac_groups

  - `mode_updated_at: string or null`

    When the mode last changed, in RFC 3339 format, or `null` if it never has.

    format: date-time

  - `rbac_group_order: array of string`

    The ID of every RBAC Group with settings, deleted groups included, highest precedence first.

  - `rbac_group_order_version: string`

    An opaque version of `rbac_group_order`, which changes whenever the order does. Send it back with a new order.

#### Example

```bash
curl https://api.anthropic.com/v1/organizations/claude_code/managed_settings/configuration \
    -H 'anthropic-version: 2026-10-21' \
    -H 'anthropic-beta: ce-claude-code-managed-settings-2026-10-06' \
    -H "Authorization: Bearer $ANTHROPIC_API_KEY"
```

##### Response (200)

```json
{
  "mode": {
    "type": "organization"
  },
  "mode_updated_at": "2019-12-27T18:11:19.117Z",
  "rbac_group_order": [
    "rbac_group_012rppKaSVsmTo6NqRDXQXNF"
  ],
  "rbac_group_order_version": "rbac_group_order_version",
  "type": "claude_code_managed_settings_configuration"
}
```

### Update Claude Code Managed Settings Configuration

**POST** `/v1/organizations/claude_code/managed_settings/configuration`

Change the organization's Claude Code managed settings mode, the RBAC Group order, or both, in one atomic write.

To change the order, send `rbac_group_order` with the `rbac_group_order_version` from the read the change is based on. If the order has changed since that read, the request returns `409`: read it again and retry. To switch modes only if the order has not changed, send the current `rbac_group_order` and `rbac_group_order_version` with the new `mode`.

A switch to `rbac_groups` mode with no RBAC Group settings and no default settings copies the organization settings into a new default, in the same write, so members keep the settings they had. The copy does not follow later changes to the organization settings. If the organization settings cannot be copied, the request returns `400` and changes nothing. If they cannot be read, are over 1 MiB or are not valid, setting the default settings first avoids the copy.

After a switch to `rbac_groups` mode, a member in no listed RBAC Group receives the default settings, or no settings if no default is set, not the organization settings.

**Accepted credentials:** an organization-level Admin API key with the `write:claude_code_managed_settings` scope.

Every request must include the beta header `anthropic-beta: ce-claude-code-managed-settings-2026-10-06`. A request without it, or from an organization not enabled for this beta, returns `404`. The Claude Code Managed Settings API is in beta and is available to Claude Enterprise organizations only.

A write that returns `503` may have applied. Retrying it is safe.

#### Headers

- `"anthropic-version": optional string`

  The version of the Claude API you want to use.

  Read more about versioning and our version history [here](https://platform.claude.com/docs/en/api/versioning?sdk=http).

- `"anthropic-beta": array of AnthropicBeta`

  This endpoint is in beta: requests must send `ce-claude-code-managed-settings-2026-10-06` in this header.

  - `string`

  - `"computer-use-2024-10-22"`

  - `"computer-use-2025-01-24"`

  - `"output-128k-2025-02-19"`

  - `"mcp-client-2025-04-04"`

  - `"mcp-client-2025-11-20"`

  - `"dev-full-thinking-2025-05-14"`

  - `"interleaved-thinking-2025-05-14"`

  - `"code-execution-2025-05-22"`

  - `"context-1m-2025-08-07"`

  - `"context-management-2025-06-27"`

  - `"model-context-window-exceeded-2025-08-26"`

  - `"fast-mode-2026-02-01"`

  - `"output-300k-2026-03-24"`

  - `"user-profiles-2026-03-24"`

  - `"user-profiles-2026-08-18"`

  - `"user-profiles-2026-09-04"`

  - `"advisor-tool-2026-03-01"`

  - `"managed-agents-2026-04-01"`

  - `"dreaming-2026-04-21"`

  - `"thinking-token-count-2026-05-13"`

  - `"server-side-fallback-2026-06-01"`

  - `"server-side-fallback-2026-07-01"`

  - `"fallback-credit-2026-06-01"`

  - `"fallback-credit-2026-07-01"`

  - `"agent-memory-2026-07-22"`

  - `"mid-conversation-tool-changes-2026-07-01"`

  - `"compact-2026-01-12"`

  - `"computer-use-2025-11-24"`

  - `"mcp-tunnels-2026-06-22"`

  - `"structured-outputs-2025-11-13"`

  - `"task-budgets-2026-03-13"`

  - `"thinking-display-updates-2026-08-18"`

  - `"mid-conversation-output-config-2026-07-01"`

  - `"thinking-binding-controls-2026-08-01"`

  - `"mid-conversation-system-clear-at-2026-08-21"`

  - `"compact-2026-09-04"`

  - `"inline-tools-2026-09-15"`

  - `"mcp-client-2026-09-15"`

  - `"ce-plugins-2026-09-01"`

  - `"spend-limit-reads-2026-09-26"`

  - `"telemetry-destinations-2026-08-11"`

  - `"webhooks-2026-10-07"`

  - `"admin-user-sign-out-2026-10-08"`

  - `"message-threads-2026-08-12"`

  - `"analytics-usage-cost-2026-08-24"`

  - `"experimental-claude-tag-2026-10-21"`

  - `"admin-ip-allowlist-2026-10-22"`

  - `"ce-claude-code-managed-settings-2026-10-06"`

  - `"ce-connectors-2026-09-16"`

  - `"ce-project-tags-2026-10-09"`

  - `"efs-2026-10-01"`

  - `"google-managed-data-controls-2026-09-01"`

  - `"mcp-client-2026-11-21"`

  - `"platform-efs-attestation-2026-11-05"`

  - `"resumption-2026-10-08"`

  - `"thinking-display-titles-2026-12-01"`

  - `"user-profiles-billing-2026-10-01"`

#### Body parameters

- `mode: optional BetaClaudeCodeManagedSettingsModeParam`

  The new mode, as an object such as `{"type": "rbac_groups"}`.

  - `BetaClaudeCodeManagedSettingsOrganizationModeParam object`

    - `type: "organization"`

  - `BetaClaudeCodeManagedSettingsRBACGroupsModeParam object`

    - `type: "rbac_groups"`

- `rbac_group_order: optional array of string`

  Every RBAC Group that has settings, each listed once, in the new order, highest precedence first. Requires `rbac_group_order_version`.

- `rbac_group_order_version: optional string`

  The `rbac_group_order_version` from the read this change is based on. Requires `rbac_group_order`.

#### Returns

- `BetaClaudeCodeManagedSettingsConfiguration object`

  - `type: "claude_code_managed_settings_configuration"`

    Always `claude_code_managed_settings_configuration`.

    default: claude_code_managed_settings_configuration

  - `mode: BetaClaudeCodeManagedSettingsMode`

    How the organization serves managed settings. In `organization` mode every member receives the organization settings, which are set in claude.ai. In `rbac_groups` mode each member receives the settings of the first RBAC Group in `rbac_group_order` that they belong to. A member in none of them receives the default settings, or no settings if no default is set.

    - `BetaClaudeCodeManagedSettingsOrganizationMode object`

      - `type: "organization"`

        Always `organization`.

        default: organization

    - `BetaClaudeCodeManagedSettingsRBACGroupsMode object`

      - `type: "rbac_groups"`

        Always `rbac_groups`.

        default: rbac_groups

  - `mode_updated_at: string or null`

    When the mode last changed, in RFC 3339 format, or `null` if it never has.

    format: date-time

  - `rbac_group_order: array of string`

    The ID of every RBAC Group with settings, deleted groups included, highest precedence first.

  - `rbac_group_order_version: string`

    An opaque version of `rbac_group_order`, which changes whenever the order does. Send it back with a new order.

#### Errors

Any method can also return the general [HTTP errors](https://platform.claude.com/docs/en/api/errors?sdk=http).

Each code below is the value of `error.details.error_code` in the response body.

- `cmek_key_disabled` (HTTP status 400)

  The workspace's customer-managed encryption key is disabled or revoked. Re-enable the key, then retry.

- `request_body_timeout` (HTTP status 400)

  The request body did not finish arriving in time, so nothing was done. Send a smaller body, or send it over a faster connection.

- `settings_document_limit_exceeded` (HTTP status 400)

  The organization has reached its limit of settings documents, counting unused ones. An owner can remove unused documents in claude.ai. Deleting a group's settings or clearing the default settings also frees a document, if nothing else uses it. None of these works once the organization has also reached its settings history limit.

- `settings_history_limit_exceeded` (HTTP status 400)

  The organization has reached its settings history limit, a cap on stored versions of its settings documents. Nothing in the API or claude.ai lowers the count, so contact support. Creating or deleting group settings, creating or clearing the default settings, and reordering are refused. Changing the mode still works, unless it would copy the organization settings into a new default.

- `sandbox_egress_restricted` (HTTP status 403)

  The request came from a Claude sandbox with restricted network access, which is not allowed to make this request. Send it from outside the sandbox, or from a sandbox with unrestricted network access.

#### Example

```bash
curl https://api.anthropic.com/v1/organizations/claude_code/managed_settings/configuration \
    -H 'Content-Type: application/json' \
    -H 'anthropic-version: 2026-10-21' \
    -H 'anthropic-beta: ce-claude-code-managed-settings-2026-10-06' \
    -H "Authorization: Bearer $ANTHROPIC_API_KEY" \
    -d '{}'
```

##### Response (200)

```json
{
  "mode": {
    "type": "organization"
  },
  "mode_updated_at": "2019-12-27T18:11:19.117Z",
  "rbac_group_order": [
    "rbac_group_012rppKaSVsmTo6NqRDXQXNF"
  ],
  "rbac_group_order_version": "rbac_group_order_version",
  "type": "claude_code_managed_settings_configuration"
}
```

## Claude Code › Managed Settings › RBAC Groups

### List RBAC Group Claude Code Managed Settings

**GET** `/v1/organizations/claude_code/managed_settings/rbac_groups`

List the RBAC Groups that have Claude Code managed settings, highest precedence first.

Each entry gives the group's status and timestamps, not its settings. The list includes deleted groups that still have settings, and leaves out the default settings. If the order changes between pages, the request returns `409`: list again from the first page.

**Accepted credentials:** an organization-level Admin API key with the `read:claude_code_managed_settings` scope.

Every request must include the beta header `anthropic-beta: ce-claude-code-managed-settings-2026-10-06`. A request without it, or from an organization not enabled for this beta, returns `404`. The Claude Code Managed Settings API is in beta and is available to Claude Enterprise organizations only.

#### Query parameters

- `limit: optional number`

  Number of items to return per page.

  Defaults to `20`. Ranges from `1` to `100`.

  minimum: 1, maximum: 100

- `page: optional string`

  Optionally set to the `next_page` token from the previous response.

#### Headers

- `"anthropic-version": optional string`

  The version of the Claude API you want to use.

  Read more about versioning and our version history [here](https://platform.claude.com/docs/en/api/versioning?sdk=http).

- `"anthropic-beta": array of AnthropicBeta`

  This endpoint is in beta: requests must send `ce-claude-code-managed-settings-2026-10-06` in this header.

  - `string`

  - `"computer-use-2024-10-22"`

  - `"computer-use-2025-01-24"`

  - `"output-128k-2025-02-19"`

  - `"mcp-client-2025-04-04"`

  - `"mcp-client-2025-11-20"`

  - `"dev-full-thinking-2025-05-14"`

  - `"interleaved-thinking-2025-05-14"`

  - `"code-execution-2025-05-22"`

  - `"context-1m-2025-08-07"`

  - `"context-management-2025-06-27"`

  - `"model-context-window-exceeded-2025-08-26"`

  - `"fast-mode-2026-02-01"`

  - `"output-300k-2026-03-24"`

  - `"user-profiles-2026-03-24"`

  - `"user-profiles-2026-08-18"`

  - `"user-profiles-2026-09-04"`

  - `"advisor-tool-2026-03-01"`

  - `"managed-agents-2026-04-01"`

  - `"dreaming-2026-04-21"`

  - `"thinking-token-count-2026-05-13"`

  - `"server-side-fallback-2026-06-01"`

  - `"server-side-fallback-2026-07-01"`

  - `"fallback-credit-2026-06-01"`

  - `"fallback-credit-2026-07-01"`

  - `"agent-memory-2026-07-22"`

  - `"mid-conversation-tool-changes-2026-07-01"`

  - `"compact-2026-01-12"`

  - `"computer-use-2025-11-24"`

  - `"mcp-tunnels-2026-06-22"`

  - `"structured-outputs-2025-11-13"`

  - `"task-budgets-2026-03-13"`

  - `"thinking-display-updates-2026-08-18"`

  - `"mid-conversation-output-config-2026-07-01"`

  - `"thinking-binding-controls-2026-08-01"`

  - `"mid-conversation-system-clear-at-2026-08-21"`

  - `"compact-2026-09-04"`

  - `"inline-tools-2026-09-15"`

  - `"mcp-client-2026-09-15"`

  - `"ce-plugins-2026-09-01"`

  - `"spend-limit-reads-2026-09-26"`

  - `"telemetry-destinations-2026-08-11"`

  - `"webhooks-2026-10-07"`

  - `"admin-user-sign-out-2026-10-08"`

  - `"message-threads-2026-08-12"`

  - `"analytics-usage-cost-2026-08-24"`

  - `"experimental-claude-tag-2026-10-21"`

  - `"admin-ip-allowlist-2026-10-22"`

  - `"ce-claude-code-managed-settings-2026-10-06"`

  - `"ce-connectors-2026-09-16"`

  - `"ce-project-tags-2026-10-09"`

  - `"efs-2026-10-01"`

  - `"google-managed-data-controls-2026-09-01"`

  - `"mcp-client-2026-11-21"`

  - `"platform-efs-attestation-2026-11-05"`

  - `"resumption-2026-10-08"`

  - `"thinking-display-titles-2026-12-01"`

  - `"user-profiles-billing-2026-10-01"`

#### Returns

- `data: array of BetaClaudeCodeRBACGroupManagedSettingsSummary`

  The RBAC Groups with settings on this page, highest precedence first.

  - `type: "claude_code_rbac_group_managed_settings_summary"`

    Always `claude_code_rbac_group_managed_settings_summary`.

    default: claude_code_rbac_group_managed_settings_summary

  - `created_at: string`

    When the settings document this group uses was first stored, in RFC 3339 format. This can be earlier than when the group got its settings, and it changes if the group gets a different document.

    format: date-time

  - `rbac_group_id: string`

    The RBAC Group's ID, prefixed `rbac_group_`.

  - `rbac_group_status: BetaClaudeCodeRBACGroupStatus`

    Whether the group is still one of the organization's RBAC Groups. Its `type` is `active` if it is, `deleted` if it is not, and `unknown` if that cannot be checked right now. A deleted group's settings stay in `rbac_group_order` but match no member.

    - `BetaClaudeCodeRBACGroupStatusActive object`

      - `type: "active"`

        Always `active`.

        default: active

    - `BetaClaudeCodeRBACGroupStatusDeleted object`

      - `type: "deleted"`

        Always `deleted`.

        default: deleted

    - `BetaClaudeCodeRBACGroupStatusUnknown object`

      - `type: "unknown"`

        Always `unknown`.

        default: unknown

  - `updated_at: string`

    When this group's settings or its position in the order last changed, in RFC 3339 format. Its position changes whenever the number of groups ahead of it changes.

    format: date-time

- `next_page: string or null`

  Token to provide in as `page` in the subsequent request to retrieve the next page of data.

#### Example

```bash
curl https://api.anthropic.com/v1/organizations/claude_code/managed_settings/rbac_groups \
    -H 'anthropic-version: 2026-10-21' \
    -H 'anthropic-beta: ce-claude-code-managed-settings-2026-10-06' \
    -H "Authorization: Bearer $ANTHROPIC_API_KEY"
```

##### Response (200)

```json
{
  "data": [
    {
      "created_at": "2019-12-27T18:11:19.117Z",
      "rbac_group_id": "rbac_group_012rppKaSVsmTo6NqRDXQXNF",
      "rbac_group_status": {
        "type": "active"
      },
      "type": "claude_code_rbac_group_managed_settings_summary",
      "updated_at": "2019-12-27T18:11:19.117Z"
    }
  ],
  "next_page": "next_page"
}
```

### Get RBAC Group Claude Code Managed Settings

**GET** `/v1/organizations/claude_code/managed_settings/rbac_groups/{rbac_group_id}`

Retrieve an RBAC Group's Claude Code managed settings.

**Accepted credentials:** an organization-level Admin API key with the `read:claude_code_managed_settings` scope.

Every request must include the beta header `anthropic-beta: ce-claude-code-managed-settings-2026-10-06`. A request without it, or from an organization not enabled for this beta, returns `404`. The Claude Code Managed Settings API is in beta and is available to Claude Enterprise organizations only.

#### Path parameters

- `rbac_group_id: string`

  The RBAC Group's ID, prefixed `rbac_group_`.

#### Headers

- `"anthropic-version": optional string`

  The version of the Claude API you want to use.

  Read more about versioning and our version history [here](https://platform.claude.com/docs/en/api/versioning?sdk=http).

- `"anthropic-beta": array of AnthropicBeta`

  This endpoint is in beta: requests must send `ce-claude-code-managed-settings-2026-10-06` in this header.

  - `string`

  - `"computer-use-2024-10-22"`

  - `"computer-use-2025-01-24"`

  - `"output-128k-2025-02-19"`

  - `"mcp-client-2025-04-04"`

  - `"mcp-client-2025-11-20"`

  - `"dev-full-thinking-2025-05-14"`

  - `"interleaved-thinking-2025-05-14"`

  - `"code-execution-2025-05-22"`

  - `"context-1m-2025-08-07"`

  - `"context-management-2025-06-27"`

  - `"model-context-window-exceeded-2025-08-26"`

  - `"fast-mode-2026-02-01"`

  - `"output-300k-2026-03-24"`

  - `"user-profiles-2026-03-24"`

  - `"user-profiles-2026-08-18"`

  - `"user-profiles-2026-09-04"`

  - `"advisor-tool-2026-03-01"`

  - `"managed-agents-2026-04-01"`

  - `"dreaming-2026-04-21"`

  - `"thinking-token-count-2026-05-13"`

  - `"server-side-fallback-2026-06-01"`

  - `"server-side-fallback-2026-07-01"`

  - `"fallback-credit-2026-06-01"`

  - `"fallback-credit-2026-07-01"`

  - `"agent-memory-2026-07-22"`

  - `"mid-conversation-tool-changes-2026-07-01"`

  - `"compact-2026-01-12"`

  - `"computer-use-2025-11-24"`

  - `"mcp-tunnels-2026-06-22"`

  - `"structured-outputs-2025-11-13"`

  - `"task-budgets-2026-03-13"`

  - `"thinking-display-updates-2026-08-18"`

  - `"mid-conversation-output-config-2026-07-01"`

  - `"thinking-binding-controls-2026-08-01"`

  - `"mid-conversation-system-clear-at-2026-08-21"`

  - `"compact-2026-09-04"`

  - `"inline-tools-2026-09-15"`

  - `"mcp-client-2026-09-15"`

  - `"ce-plugins-2026-09-01"`

  - `"spend-limit-reads-2026-09-26"`

  - `"telemetry-destinations-2026-08-11"`

  - `"webhooks-2026-10-07"`

  - `"admin-user-sign-out-2026-10-08"`

  - `"message-threads-2026-08-12"`

  - `"analytics-usage-cost-2026-08-24"`

  - `"experimental-claude-tag-2026-10-21"`

  - `"admin-ip-allowlist-2026-10-22"`

  - `"ce-claude-code-managed-settings-2026-10-06"`

  - `"ce-connectors-2026-09-16"`

  - `"ce-project-tags-2026-10-09"`

  - `"efs-2026-10-01"`

  - `"google-managed-data-controls-2026-09-01"`

  - `"mcp-client-2026-11-21"`

  - `"platform-efs-attestation-2026-11-05"`

  - `"resumption-2026-10-08"`

  - `"thinking-display-titles-2026-12-01"`

  - `"user-profiles-billing-2026-10-01"`

#### Returns

- `BetaClaudeCodeRBACGroupManagedSettings object`

  - `type: "claude_code_rbac_group_managed_settings"`

    Always `claude_code_rbac_group_managed_settings`.

    default: claude_code_rbac_group_managed_settings

  - `created_at: string`

    When the settings document this group uses was first stored, in RFC 3339 format. This can be earlier than when the group got its settings, and it changes if the group gets a different document.

    format: date-time

  - `rbac_group_id: string`

    The RBAC Group's ID, prefixed `rbac_group_`.

  - `rbac_group_status: BetaClaudeCodeRBACGroupStatus`

    Whether the group is still one of the organization's RBAC Groups. Its `type` is `active` if it is, `deleted` if it is not, and `unknown` if that cannot be checked right now. A deleted group's settings stay in `rbac_group_order` but match no member.

    - `BetaClaudeCodeRBACGroupStatusActive object`

      - `type: "active"`

        Always `active`.

        default: active

    - `BetaClaudeCodeRBACGroupStatusDeleted object`

      - `type: "deleted"`

        Always `deleted`.

        default: deleted

    - `BetaClaudeCodeRBACGroupStatusUnknown object`

      - `type: "unknown"`

        Always `unknown`.

        default: unknown

  - `settings: map[unknown] or null`

    The group's settings document, or `null` if it can no longer be read. Replacing it fixes this.

  - `updated_at: string`

    When this group's settings or its position in the order last changed, in RFC 3339 format. Its position changes whenever the number of groups ahead of it changes.

    format: date-time

#### Errors

Any method can also return the general [HTTP errors](https://platform.claude.com/docs/en/api/errors?sdk=http).

Each code below is the value of `error.details.error_code` in the response body.

- `cmek_feature_unsupported` (HTTP status 400)

  This stored settings document currently cannot be read or replaced. Contact support, or, if you no longer need these settings, delete the group's settings or clear the default.

- `cmek_key_disabled` (HTTP status 400)

  The workspace's customer-managed encryption key is disabled or revoked. Re-enable the key, then retry.

- `rbac_group_managed_settings_not_found` (HTTP status 404)

  This RBAC Group has no Claude Code managed settings.

#### Example

```bash
curl https://api.anthropic.com/v1/organizations/claude_code/managed_settings/rbac_groups/$RBAC_GROUP_ID \
    -H 'anthropic-version: 2026-10-21' \
    -H 'anthropic-beta: ce-claude-code-managed-settings-2026-10-06' \
    -H "Authorization: Bearer $ANTHROPIC_API_KEY"
```

##### Response (200)

```json
{
  "created_at": "2019-12-27T18:11:19.117Z",
  "rbac_group_id": "rbac_group_012rppKaSVsmTo6NqRDXQXNF",
  "rbac_group_status": {
    "type": "active"
  },
  "settings": {
    "foo": "bar"
  },
  "type": "claude_code_rbac_group_managed_settings",
  "updated_at": "2019-12-27T18:11:19.117Z"
}
```

### Set RBAC Group Claude Code Managed Settings

**POST** `/v1/organizations/claude_code/managed_settings/rbac_groups/{rbac_group_id}`

Create or replace an RBAC Group's Claude Code managed settings.

New settings join the end of `rbac_group_order`, and existing settings keep their place. Until the group is moved up, its members who also belong to an earlier group keep that group's settings. In `organization` mode a write changes no member's settings until the organization switches to `rbac_groups` mode. Once a group has settings, that switch no longer copies the organization settings into default settings, so members in no RBAC Group in `rbac_group_order` receive no settings unless you set the default settings before the switch.

Get the group's ID from the RBAC Groups API. One key can hold `read:rbac_groups` and `write:claude_code_managed_settings`.

**Accepted credentials:** an organization-level Admin API key with the `write:claude_code_managed_settings` scope.

Every request must include the beta header `anthropic-beta: ce-claude-code-managed-settings-2026-10-06`. A request without it, or from an organization not enabled for this beta, returns `404`. The Claude Code Managed Settings API is in beta and is available to Claude Enterprise organizations only.

A write that returns `503` may have applied. Retrying it is safe.

#### Path parameters

- `rbac_group_id: string`

  The RBAC Group's ID, prefixed `rbac_group_`.

#### Headers

- `"anthropic-version": optional string`

  The version of the Claude API you want to use.

  Read more about versioning and our version history [here](https://platform.claude.com/docs/en/api/versioning?sdk=http).

- `"anthropic-beta": array of AnthropicBeta`

  This endpoint is in beta: requests must send `ce-claude-code-managed-settings-2026-10-06` in this header.

  - `string`

  - `"computer-use-2024-10-22"`

  - `"computer-use-2025-01-24"`

  - `"output-128k-2025-02-19"`

  - `"mcp-client-2025-04-04"`

  - `"mcp-client-2025-11-20"`

  - `"dev-full-thinking-2025-05-14"`

  - `"interleaved-thinking-2025-05-14"`

  - `"code-execution-2025-05-22"`

  - `"context-1m-2025-08-07"`

  - `"context-management-2025-06-27"`

  - `"model-context-window-exceeded-2025-08-26"`

  - `"fast-mode-2026-02-01"`

  - `"output-300k-2026-03-24"`

  - `"user-profiles-2026-03-24"`

  - `"user-profiles-2026-08-18"`

  - `"user-profiles-2026-09-04"`

  - `"advisor-tool-2026-03-01"`

  - `"managed-agents-2026-04-01"`

  - `"dreaming-2026-04-21"`

  - `"thinking-token-count-2026-05-13"`

  - `"server-side-fallback-2026-06-01"`

  - `"server-side-fallback-2026-07-01"`

  - `"fallback-credit-2026-06-01"`

  - `"fallback-credit-2026-07-01"`

  - `"agent-memory-2026-07-22"`

  - `"mid-conversation-tool-changes-2026-07-01"`

  - `"compact-2026-01-12"`

  - `"computer-use-2025-11-24"`

  - `"mcp-tunnels-2026-06-22"`

  - `"structured-outputs-2025-11-13"`

  - `"task-budgets-2026-03-13"`

  - `"thinking-display-updates-2026-08-18"`

  - `"mid-conversation-output-config-2026-07-01"`

  - `"thinking-binding-controls-2026-08-01"`

  - `"mid-conversation-system-clear-at-2026-08-21"`

  - `"compact-2026-09-04"`

  - `"inline-tools-2026-09-15"`

  - `"mcp-client-2026-09-15"`

  - `"ce-plugins-2026-09-01"`

  - `"spend-limit-reads-2026-09-26"`

  - `"telemetry-destinations-2026-08-11"`

  - `"webhooks-2026-10-07"`

  - `"admin-user-sign-out-2026-10-08"`

  - `"message-threads-2026-08-12"`

  - `"analytics-usage-cost-2026-08-24"`

  - `"experimental-claude-tag-2026-10-21"`

  - `"admin-ip-allowlist-2026-10-22"`

  - `"ce-claude-code-managed-settings-2026-10-06"`

  - `"ce-connectors-2026-09-16"`

  - `"ce-project-tags-2026-10-09"`

  - `"efs-2026-10-01"`

  - `"google-managed-data-controls-2026-09-01"`

  - `"mcp-client-2026-11-21"`

  - `"platform-efs-attestation-2026-11-05"`

  - `"resumption-2026-10-08"`

  - `"thinking-display-titles-2026-12-01"`

  - `"user-profiles-billing-2026-10-01"`

#### Body parameters

- `settings: map[unknown]`

  The whole settings document, a JSON object of Claude Code managed settings. It replaces any stored document. At most 1 MiB, measured as compact JSON with non-ASCII characters written as Unicode escapes.

#### Returns

- `BetaClaudeCodeRBACGroupManagedSettings object`

  - `type: "claude_code_rbac_group_managed_settings"`

    Always `claude_code_rbac_group_managed_settings`.

    default: claude_code_rbac_group_managed_settings

  - `created_at: string`

    When the settings document this group uses was first stored, in RFC 3339 format. This can be earlier than when the group got its settings, and it changes if the group gets a different document.

    format: date-time

  - `rbac_group_id: string`

    The RBAC Group's ID, prefixed `rbac_group_`.

  - `rbac_group_status: BetaClaudeCodeRBACGroupStatus`

    Whether the group is still one of the organization's RBAC Groups. Its `type` is `active` if it is, `deleted` if it is not, and `unknown` if that cannot be checked right now. A deleted group's settings stay in `rbac_group_order` but match no member.

    - `BetaClaudeCodeRBACGroupStatusActive object`

      - `type: "active"`

        Always `active`.

        default: active

    - `BetaClaudeCodeRBACGroupStatusDeleted object`

      - `type: "deleted"`

        Always `deleted`.

        default: deleted

    - `BetaClaudeCodeRBACGroupStatusUnknown object`

      - `type: "unknown"`

        Always `unknown`.

        default: unknown

  - `settings: map[unknown] or null`

    The group's settings document, or `null` if it can no longer be read. Replacing it fixes this.

  - `updated_at: string`

    When this group's settings or its position in the order last changed, in RFC 3339 format. Its position changes whenever the number of groups ahead of it changes.

    format: date-time

#### Errors

Any method can also return the general [HTTP errors](https://platform.claude.com/docs/en/api/errors?sdk=http).

Each code below is the value of `error.details.error_code` in the response body.

- `cmek_feature_unsupported` (HTTP status 400)

  This stored settings document currently cannot be read or replaced. Contact support, or, if you no longer need these settings, delete the group's settings or clear the default.

- `cmek_key_disabled` (HTTP status 400)

  The workspace's customer-managed encryption key is disabled or revoked. Re-enable the key, then retry.

- `rbac_group_order_limit_exceeded` (HTTP status 400)

  The RBAC Group order already has the most groups allowed. Delete another group's settings first.

- `request_body_timeout` (HTTP status 400)

  The request body did not finish arriving in time, so nothing was done. Send a smaller body, or send it over a faster connection.

- `settings_document_limit_exceeded` (HTTP status 400)

  The organization has reached its limit of settings documents, counting unused ones. An owner can remove unused documents in claude.ai. Deleting a group's settings or clearing the default settings also frees a document, if nothing else uses it. None of these works once the organization has also reached its settings history limit.

- `settings_history_limit_exceeded` (HTTP status 400)

  The organization has reached its settings history limit, a cap on stored versions of its settings documents. Nothing in the API or claude.ai lowers the count, so contact support. Creating or deleting group settings, creating or clearing the default settings, and reordering are refused. Changing the mode still works, unless it would copy the organization settings into a new default.

- `sandbox_egress_restricted` (HTTP status 403)

  The request came from a Claude sandbox with restricted network access, which is not allowed to make this request. Send it from outside the sandbox, or from a sandbox with unrestricted network access.

- `rbac_group_not_found` (HTTP status 404)

  The RBAC Group is not one of the organization's groups.

#### Example

```bash
curl https://api.anthropic.com/v1/organizations/claude_code/managed_settings/rbac_groups/$RBAC_GROUP_ID \
    -H 'Content-Type: application/json' \
    -H 'anthropic-version: 2026-10-21' \
    -H 'anthropic-beta: ce-claude-code-managed-settings-2026-10-06' \
    -H "Authorization: Bearer $ANTHROPIC_API_KEY" \
    -d '{
          "settings": {
            "permissions": {
              "deny": [
                "Read(./.env)"
              ]
            }
          }
        }'
```

##### Response (200)

```json
{
  "created_at": "2019-12-27T18:11:19.117Z",
  "rbac_group_id": "rbac_group_012rppKaSVsmTo6NqRDXQXNF",
  "rbac_group_status": {
    "type": "active"
  },
  "settings": {
    "foo": "bar"
  },
  "type": "claude_code_rbac_group_managed_settings",
  "updated_at": "2019-12-27T18:11:19.117Z"
}
```

### Delete RBAC Group Claude Code Managed Settings

**DELETE** `/v1/organizations/claude_code/managed_settings/rbac_groups/{rbac_group_id}`

Delete an RBAC Group's Claude Code managed settings and remove the group from `rbac_group_order`.

A group with no settings returns `404` with the error code `rbac_group_managed_settings_not_found`. That code on a retry of a delete that returned `503` means the settings are gone.

**Accepted credentials:** an organization-level Admin API key with the `write:claude_code_managed_settings` scope.

Every request must include the beta header `anthropic-beta: ce-claude-code-managed-settings-2026-10-06`. A request without it, or from an organization not enabled for this beta, returns `404`. The Claude Code Managed Settings API is in beta and is available to Claude Enterprise organizations only.

A write that returns `503` may have applied. Retrying it is safe.

#### Path parameters

- `rbac_group_id: string`

  The RBAC Group's ID, prefixed `rbac_group_`.

#### Headers

- `"anthropic-version": optional string`

  The version of the Claude API you want to use.

  Read more about versioning and our version history [here](https://platform.claude.com/docs/en/api/versioning?sdk=http).

- `"anthropic-beta": array of AnthropicBeta`

  This endpoint is in beta: requests must send `ce-claude-code-managed-settings-2026-10-06` in this header.

  - `string`

  - `"computer-use-2024-10-22"`

  - `"computer-use-2025-01-24"`

  - `"output-128k-2025-02-19"`

  - `"mcp-client-2025-04-04"`

  - `"mcp-client-2025-11-20"`

  - `"dev-full-thinking-2025-05-14"`

  - `"interleaved-thinking-2025-05-14"`

  - `"code-execution-2025-05-22"`

  - `"context-1m-2025-08-07"`

  - `"context-management-2025-06-27"`

  - `"model-context-window-exceeded-2025-08-26"`

  - `"fast-mode-2026-02-01"`

  - `"output-300k-2026-03-24"`

  - `"user-profiles-2026-03-24"`

  - `"user-profiles-2026-08-18"`

  - `"user-profiles-2026-09-04"`

  - `"advisor-tool-2026-03-01"`

  - `"managed-agents-2026-04-01"`

  - `"dreaming-2026-04-21"`

  - `"thinking-token-count-2026-05-13"`

  - `"server-side-fallback-2026-06-01"`

  - `"server-side-fallback-2026-07-01"`

  - `"fallback-credit-2026-06-01"`

  - `"fallback-credit-2026-07-01"`

  - `"agent-memory-2026-07-22"`

  - `"mid-conversation-tool-changes-2026-07-01"`

  - `"compact-2026-01-12"`

  - `"computer-use-2025-11-24"`

  - `"mcp-tunnels-2026-06-22"`

  - `"structured-outputs-2025-11-13"`

  - `"task-budgets-2026-03-13"`

  - `"thinking-display-updates-2026-08-18"`

  - `"mid-conversation-output-config-2026-07-01"`

  - `"thinking-binding-controls-2026-08-01"`

  - `"mid-conversation-system-clear-at-2026-08-21"`

  - `"compact-2026-09-04"`

  - `"inline-tools-2026-09-15"`

  - `"mcp-client-2026-09-15"`

  - `"ce-plugins-2026-09-01"`

  - `"spend-limit-reads-2026-09-26"`

  - `"telemetry-destinations-2026-08-11"`

  - `"webhooks-2026-10-07"`

  - `"admin-user-sign-out-2026-10-08"`

  - `"message-threads-2026-08-12"`

  - `"analytics-usage-cost-2026-08-24"`

  - `"experimental-claude-tag-2026-10-21"`

  - `"admin-ip-allowlist-2026-10-22"`

  - `"ce-claude-code-managed-settings-2026-10-06"`

  - `"ce-connectors-2026-09-16"`

  - `"ce-project-tags-2026-10-09"`

  - `"efs-2026-10-01"`

  - `"google-managed-data-controls-2026-09-01"`

  - `"mcp-client-2026-11-21"`

  - `"platform-efs-attestation-2026-11-05"`

  - `"resumption-2026-10-08"`

  - `"thinking-display-titles-2026-12-01"`

  - `"user-profiles-billing-2026-10-01"`

#### Returns

- `BetaDeletedClaudeCodeRBACGroupManagedSettings object`

  - `type: "claude_code_rbac_group_managed_settings_deleted"`

    Always `claude_code_rbac_group_managed_settings_deleted`.

    default: claude_code_rbac_group_managed_settings_deleted

  - `rbac_group_id: string`

    The RBAC Group's ID, prefixed `rbac_group_`.

#### Errors

Any method can also return the general [HTTP errors](https://platform.claude.com/docs/en/api/errors?sdk=http).

Each code below is the value of `error.details.error_code` in the response body.

- `cmek_key_disabled` (HTTP status 400)

  The workspace's customer-managed encryption key is disabled or revoked. Re-enable the key, then retry.

- `settings_history_limit_exceeded` (HTTP status 400)

  The organization has reached its settings history limit, a cap on stored versions of its settings documents. Nothing in the API or claude.ai lowers the count, so contact support. Creating or deleting group settings, creating or clearing the default settings, and reordering are refused. Changing the mode still works, unless it would copy the organization settings into a new default.

- `sandbox_egress_restricted` (HTTP status 403)

  The request came from a Claude sandbox with restricted network access, which is not allowed to make this request. Send it from outside the sandbox, or from a sandbox with unrestricted network access.

- `rbac_group_managed_settings_not_found` (HTTP status 404)

  This RBAC Group has no Claude Code managed settings.

#### Example

```bash
curl https://api.anthropic.com/v1/organizations/claude_code/managed_settings/rbac_groups/$RBAC_GROUP_ID \
    -X DELETE \
    -H 'anthropic-version: 2026-10-21' \
    -H 'anthropic-beta: ce-claude-code-managed-settings-2026-10-06' \
    -H "Authorization: Bearer $ANTHROPIC_API_KEY"
```

##### Response (200)

```json
{
  "rbac_group_id": "rbac_group_012rppKaSVsmTo6NqRDXQXNF",
  "type": "claude_code_rbac_group_managed_settings_deleted"
}
```

## Claude Code › Managed Settings › RBAC Group Default

### Get RBAC Group Default Claude Code Managed Settings

**GET** `/v1/organizations/claude_code/managed_settings/rbac_group_default`

Retrieve the default Claude Code managed settings, which members who belong to no RBAC Group in `rbac_group_order` receive in `rbac_groups` mode.

**Accepted credentials:** an organization-level Admin API key with the `read:claude_code_managed_settings` scope.

Every request must include the beta header `anthropic-beta: ce-claude-code-managed-settings-2026-10-06`. A request without it, or from an organization not enabled for this beta, returns `404`. The Claude Code Managed Settings API is in beta and is available to Claude Enterprise organizations only.

#### Headers

- `"anthropic-version": optional string`

  The version of the Claude API you want to use.

  Read more about versioning and our version history [here](https://platform.claude.com/docs/en/api/versioning?sdk=http).

- `"anthropic-beta": array of AnthropicBeta`

  This endpoint is in beta: requests must send `ce-claude-code-managed-settings-2026-10-06` in this header.

  - `string`

  - `"computer-use-2024-10-22"`

  - `"computer-use-2025-01-24"`

  - `"output-128k-2025-02-19"`

  - `"mcp-client-2025-04-04"`

  - `"mcp-client-2025-11-20"`

  - `"dev-full-thinking-2025-05-14"`

  - `"interleaved-thinking-2025-05-14"`

  - `"code-execution-2025-05-22"`

  - `"context-1m-2025-08-07"`

  - `"context-management-2025-06-27"`

  - `"model-context-window-exceeded-2025-08-26"`

  - `"fast-mode-2026-02-01"`

  - `"output-300k-2026-03-24"`

  - `"user-profiles-2026-03-24"`

  - `"user-profiles-2026-08-18"`

  - `"user-profiles-2026-09-04"`

  - `"advisor-tool-2026-03-01"`

  - `"managed-agents-2026-04-01"`

  - `"dreaming-2026-04-21"`

  - `"thinking-token-count-2026-05-13"`

  - `"server-side-fallback-2026-06-01"`

  - `"server-side-fallback-2026-07-01"`

  - `"fallback-credit-2026-06-01"`

  - `"fallback-credit-2026-07-01"`

  - `"agent-memory-2026-07-22"`

  - `"mid-conversation-tool-changes-2026-07-01"`

  - `"compact-2026-01-12"`

  - `"computer-use-2025-11-24"`

  - `"mcp-tunnels-2026-06-22"`

  - `"structured-outputs-2025-11-13"`

  - `"task-budgets-2026-03-13"`

  - `"thinking-display-updates-2026-08-18"`

  - `"mid-conversation-output-config-2026-07-01"`

  - `"thinking-binding-controls-2026-08-01"`

  - `"mid-conversation-system-clear-at-2026-08-21"`

  - `"compact-2026-09-04"`

  - `"inline-tools-2026-09-15"`

  - `"mcp-client-2026-09-15"`

  - `"ce-plugins-2026-09-01"`

  - `"spend-limit-reads-2026-09-26"`

  - `"telemetry-destinations-2026-08-11"`

  - `"webhooks-2026-10-07"`

  - `"admin-user-sign-out-2026-10-08"`

  - `"message-threads-2026-08-12"`

  - `"analytics-usage-cost-2026-08-24"`

  - `"experimental-claude-tag-2026-10-21"`

  - `"admin-ip-allowlist-2026-10-22"`

  - `"ce-claude-code-managed-settings-2026-10-06"`

  - `"ce-connectors-2026-09-16"`

  - `"ce-project-tags-2026-10-09"`

  - `"efs-2026-10-01"`

  - `"google-managed-data-controls-2026-09-01"`

  - `"mcp-client-2026-11-21"`

  - `"platform-efs-attestation-2026-11-05"`

  - `"resumption-2026-10-08"`

  - `"thinking-display-titles-2026-12-01"`

  - `"user-profiles-billing-2026-10-01"`

#### Returns

- `BetaClaudeCodeRBACGroupDefaultManagedSettings object`

  - `type: "claude_code_rbac_group_default_managed_settings"`

    Always `claude_code_rbac_group_default_managed_settings`.

    default: claude_code_rbac_group_default_managed_settings

  - `settings: map[unknown] or null`

    The default settings document, or `null` if none are set or the document can no longer be read. To tell these apart, `updated_at` is `null` only when none are set. An unreadable document stays `null` until it is replaced.

  - `updated_at: string or null`

    When the default settings last changed, in RFC 3339 format, or `null` if none are set.

    format: date-time

#### Errors

Any method can also return the general [HTTP errors](https://platform.claude.com/docs/en/api/errors?sdk=http).

Each code below is the value of `error.details.error_code` in the response body.

- `cmek_feature_unsupported` (HTTP status 400)

  This stored settings document currently cannot be read or replaced. Contact support, or, if you no longer need these settings, delete the group's settings or clear the default.

- `cmek_key_disabled` (HTTP status 400)

  The workspace's customer-managed encryption key is disabled or revoked. Re-enable the key, then retry.

#### Example

```bash
curl https://api.anthropic.com/v1/organizations/claude_code/managed_settings/rbac_group_default \
    -H 'anthropic-version: 2026-10-21' \
    -H 'anthropic-beta: ce-claude-code-managed-settings-2026-10-06' \
    -H "Authorization: Bearer $ANTHROPIC_API_KEY"
```

##### Response (200)

```json
{
  "settings": {
    "foo": "bar"
  },
  "type": "claude_code_rbac_group_default_managed_settings",
  "updated_at": "2019-12-27T18:11:19.117Z"
}
```

### Update RBAC Group Default Claude Code Managed Settings

**POST** `/v1/organizations/claude_code/managed_settings/rbac_group_default`

Set or replace the default Claude Code managed settings, or clear them with `null`.

**Accepted credentials:** an organization-level Admin API key with the `write:claude_code_managed_settings` scope.

Every request must include the beta header `anthropic-beta: ce-claude-code-managed-settings-2026-10-06`. A request without it, or from an organization not enabled for this beta, returns `404`. The Claude Code Managed Settings API is in beta and is available to Claude Enterprise organizations only.

A write that returns `503` may have applied. Retrying it is safe.

#### Headers

- `"anthropic-version": optional string`

  The version of the Claude API you want to use.

  Read more about versioning and our version history [here](https://platform.claude.com/docs/en/api/versioning?sdk=http).

- `"anthropic-beta": array of AnthropicBeta`

  This endpoint is in beta: requests must send `ce-claude-code-managed-settings-2026-10-06` in this header.

  - `string`

  - `"computer-use-2024-10-22"`

  - `"computer-use-2025-01-24"`

  - `"output-128k-2025-02-19"`

  - `"mcp-client-2025-04-04"`

  - `"mcp-client-2025-11-20"`

  - `"dev-full-thinking-2025-05-14"`

  - `"interleaved-thinking-2025-05-14"`

  - `"code-execution-2025-05-22"`

  - `"context-1m-2025-08-07"`

  - `"context-management-2025-06-27"`

  - `"model-context-window-exceeded-2025-08-26"`

  - `"fast-mode-2026-02-01"`

  - `"output-300k-2026-03-24"`

  - `"user-profiles-2026-03-24"`

  - `"user-profiles-2026-08-18"`

  - `"user-profiles-2026-09-04"`

  - `"advisor-tool-2026-03-01"`

  - `"managed-agents-2026-04-01"`

  - `"dreaming-2026-04-21"`

  - `"thinking-token-count-2026-05-13"`

  - `"server-side-fallback-2026-06-01"`

  - `"server-side-fallback-2026-07-01"`

  - `"fallback-credit-2026-06-01"`

  - `"fallback-credit-2026-07-01"`

  - `"agent-memory-2026-07-22"`

  - `"mid-conversation-tool-changes-2026-07-01"`

  - `"compact-2026-01-12"`

  - `"computer-use-2025-11-24"`

  - `"mcp-tunnels-2026-06-22"`

  - `"structured-outputs-2025-11-13"`

  - `"task-budgets-2026-03-13"`

  - `"thinking-display-updates-2026-08-18"`

  - `"mid-conversation-output-config-2026-07-01"`

  - `"thinking-binding-controls-2026-08-01"`

  - `"mid-conversation-system-clear-at-2026-08-21"`

  - `"compact-2026-09-04"`

  - `"inline-tools-2026-09-15"`

  - `"mcp-client-2026-09-15"`

  - `"ce-plugins-2026-09-01"`

  - `"spend-limit-reads-2026-09-26"`

  - `"telemetry-destinations-2026-08-11"`

  - `"webhooks-2026-10-07"`

  - `"admin-user-sign-out-2026-10-08"`

  - `"message-threads-2026-08-12"`

  - `"analytics-usage-cost-2026-08-24"`

  - `"experimental-claude-tag-2026-10-21"`

  - `"admin-ip-allowlist-2026-10-22"`

  - `"ce-claude-code-managed-settings-2026-10-06"`

  - `"ce-connectors-2026-09-16"`

  - `"ce-project-tags-2026-10-09"`

  - `"efs-2026-10-01"`

  - `"google-managed-data-controls-2026-09-01"`

  - `"mcp-client-2026-11-21"`

  - `"platform-efs-attestation-2026-11-05"`

  - `"resumption-2026-10-08"`

  - `"thinking-display-titles-2026-12-01"`

  - `"user-profiles-billing-2026-10-01"`

#### Body parameters

- `settings: map[unknown] or null`

  The whole settings document, a JSON object of Claude Code managed settings. It replaces any stored document, or `null` clears the default settings. At most 1 MiB, measured as compact JSON with non-ASCII characters written as Unicode escapes.

#### Returns

- `BetaClaudeCodeRBACGroupDefaultManagedSettings object`

  - `type: "claude_code_rbac_group_default_managed_settings"`

    Always `claude_code_rbac_group_default_managed_settings`.

    default: claude_code_rbac_group_default_managed_settings

  - `settings: map[unknown] or null`

    The default settings document, or `null` if none are set or the document can no longer be read. To tell these apart, `updated_at` is `null` only when none are set. An unreadable document stays `null` until it is replaced.

  - `updated_at: string or null`

    When the default settings last changed, in RFC 3339 format, or `null` if none are set.

    format: date-time

#### Errors

Any method can also return the general [HTTP errors](https://platform.claude.com/docs/en/api/errors?sdk=http).

Each code below is the value of `error.details.error_code` in the response body.

- `cmek_feature_unsupported` (HTTP status 400)

  This stored settings document currently cannot be read or replaced. Contact support, or, if you no longer need these settings, delete the group's settings or clear the default.

- `cmek_key_disabled` (HTTP status 400)

  The workspace's customer-managed encryption key is disabled or revoked. Re-enable the key, then retry.

- `request_body_timeout` (HTTP status 400)

  The request body did not finish arriving in time, so nothing was done. Send a smaller body, or send it over a faster connection.

- `settings_document_limit_exceeded` (HTTP status 400)

  The organization has reached its limit of settings documents, counting unused ones. An owner can remove unused documents in claude.ai. Deleting a group's settings or clearing the default settings also frees a document, if nothing else uses it. None of these works once the organization has also reached its settings history limit.

- `settings_history_limit_exceeded` (HTTP status 400)

  The organization has reached its settings history limit, a cap on stored versions of its settings documents. Nothing in the API or claude.ai lowers the count, so contact support. Creating or deleting group settings, creating or clearing the default settings, and reordering are refused. Changing the mode still works, unless it would copy the organization settings into a new default.

- `sandbox_egress_restricted` (HTTP status 403)

  The request came from a Claude sandbox with restricted network access, which is not allowed to make this request. Send it from outside the sandbox, or from a sandbox with unrestricted network access.

#### Example

```bash
curl https://api.anthropic.com/v1/organizations/claude_code/managed_settings/rbac_group_default \
    -H 'Content-Type: application/json' \
    -H 'anthropic-version: 2026-10-21' \
    -H 'anthropic-beta: ce-claude-code-managed-settings-2026-10-06' \
    -H "Authorization: Bearer $ANTHROPIC_API_KEY" \
    -d '{
          "settings": {
            "permissions": {
              "deny": [
                "Read(./.env)"
              ]
            }
          }
        }'
```

##### Response (200)

```json
{
  "settings": {
    "foo": "bar"
  },
  "type": "claude_code_rbac_group_default_managed_settings",
  "updated_at": "2019-12-27T18:11:19.117Z"
}
```