---
title: Claude Tag
url: https://platform.claude.com/docs/en/api/beta/organization/claude_tag
---

# Claude Tag

## Domain types

### Beta API Key Scope Missing Error Details

- `BetaAPIKeyScopeMissingErrorDetails object`

  - `error_code: "api_key_scope_missing"`

### Beta Bundle Attachment Not Supported Error Details

- `BetaBundleAttachmentNotSupportedErrorDetails object`

  - `error_code: "bundle_attachment_not_supported"`

### Beta Bundle Limit Exceeded Error Details

- `BetaBundleLimitExceededErrorDetails object`

  - `error_code: "bundle_limit_exceeded"`

### Beta Bundle On Call Error Details

- `BetaBundleOnCallErrorDetails object`

  - `error_code: "bundle_on_call"`

### Beta Claude Tag Credentials Not Enabled Error Details

- `BetaClaudeTagCredentialsNotEnabledErrorDetails object`

  - `error_code: "claude_tag_credentials_not_enabled"`

### Beta Claude Tag Default Setting Source

- `BetaClaudeTagDefaultSettingSource object`

  No settings level sets a value, and the built-in default applies.

  - `type: "default"`

### Beta Claude Tag Guest Policy

- `BetaClaudeTagGuestPolicy = BetaClaudeTagGuestPolicyAllow or BetaClaudeTagGuestPolicyRestrict or BetaClaudeTagGuestPolicyChannelOnly`

  What Claude does in a channel while a Slack guest is in it, for everyone in the channel. It changes nothing in a channel without Slack guests. More types can be added.

  - `BetaClaudeTagGuestPolicyAllow object`

    Claude answers in the channel.

    - `type: "allow"`

  - `BetaClaudeTagGuestPolicyRestrict object`

    Claude does not answer in the channel.

    - `type: "restrict"`

  - `BetaClaudeTagGuestPolicyChannelOnly object`

    Claude answers with only the Bundles attached to the channel itself.

    - `type: "channel_only"`

### Beta Claude Tag Guest Policy Allow

- `BetaClaudeTagGuestPolicyAllow object`

  Claude answers in the channel.

  - `type: "allow"`

### Beta Claude Tag Guest Policy Channel Only

- `BetaClaudeTagGuestPolicyChannelOnly object`

  Claude answers with only the Bundles attached to the channel itself.

  - `type: "channel_only"`

### Beta Claude Tag Guest Policy Restrict

- `BetaClaudeTagGuestPolicyRestrict object`

  Claude does not answer in the channel.

  - `type: "restrict"`

### Beta Claude Tag Reply Mode

- `BetaClaudeTagReplyMode = BetaClaudeTagReplyModeAutomatic or BetaClaudeTagReplyModeMentionOnly or BetaClaudeTagReplyModeAlwaysAwake or BetaClaudeTagReplyModeThread`

  How Claude takes part in a Slack channel. A channel alone stores one. More types can be added.

  - `BetaClaudeTagReplyModeAutomatic object`

    Claude reads along and joins in when it can help, and pauses on its own in quiet or busy channels.

    - `type: "automatic"`

  - `BetaClaudeTagReplyModeMentionOnly object`

    Claude replies only when it is @-mentioned.

    - `type: "mention_only"`

  - `BetaClaudeTagReplyModeAlwaysAwake object`

    Like `automatic`, but Claude never pauses on its own. Available where it is enabled for the channel.

    - `type: "always_awake"`

  - `BetaClaudeTagReplyModeThread object`

    Every new top-level message in the channel gets its own reply from Claude, in a thread under it. Available where it is enabled for the channel, and only once Claude has been used in the channel.

    - `type: "thread"`

### Beta Claude Tag Reply Mode Always Awake

- `BetaClaudeTagReplyModeAlwaysAwake object`

  Like `automatic`, but Claude never pauses on its own. Available where it is enabled for the channel.

  - `type: "always_awake"`

### Beta Claude Tag Reply Mode Automatic

- `BetaClaudeTagReplyModeAutomatic object`

  Claude reads along and joins in when it can help, and pauses on its own in quiet or busy channels.

  - `type: "automatic"`

### Beta Claude Tag Reply Mode Mention Only

- `BetaClaudeTagReplyModeMentionOnly object`

  Claude replies only when it is @-mentioned.

  - `type: "mention_only"`

### Beta Claude Tag Reply Mode Thread

- `BetaClaudeTagReplyModeThread object`

  Every new top-level message in the channel gets its own reply from Claude, in a thread under it. Available where it is enabled for the channel, and only once Claude has been used in the channel.

  - `type: "thread"`

### Beta Claude Tag Setting Source

- `BetaClaudeTagSettingSource = BetaClaudeTagSlackChannelSettingSource or BetaClaudeTagSlackWorkspaceSettingSource or BetaClaudeTagSlackParentChannelSettingSource or 3 more`

  The settings level a value comes from. More types can be added.

  - `BetaClaudeTagSlackChannelSettingSource object`

    The value comes from the addressed Slack channel itself.

    - `type: "slack_channel"`

    - `slack_channel_id: string`

      The channel's identifier, starting with `slch_`.

  - `BetaClaudeTagSlackWorkspaceSettingSource object`

    The value comes from a Slack workspace of the organization.

    - `type: "slack_workspace"`

    - `slack_workspace_id: string`

      The workspace's identifier, starting with `slws_`.

  - `BetaClaudeTagSlackParentChannelSettingSource object`

    The value comes from the channel that a code channel was started from. A parent channel contributes `instructions` and `environment_id` only.

    - `type: "slack_parent_channel"`

    - `slack_channel_id: string`

      The parent channel's identifier, starting with `slch_`.

  - `BetaClaudeTagSlackDefaultSettingSource object`

    The value comes from the organization's Slack defaults, which have no identifier.

    - `type: "slack_default"`

  - `BetaClaudeTagDefaultSettingSource object`

    No settings level sets a value, and the built-in default applies.

    - `type: "default"`

  - `BetaClaudeTagSlackGridChannelSettingSource object`

    The value comes from the addressed channel as it is set up under another workspace of its Enterprise Grid: a channel shared across the Grid keeps one Slack channel identifier in every workspace that sees it.

    - `type: "slack_grid_channel"`

    - `slack: BetaClaudeTagSlackChannelIdentifiers`

      Slack's own identifiers for the channel under that other workspace.

      - `channel_id: string`

        Slack's identifier for the channel, starting with `C` or `G`, such as `C0456EFGH`.

        minLength: 2, maxLength: 32

      - `workspace_id: string`

        Slack's identifier for the workspace the channel is in, starting with `T`, such as `T0123ABCD`.

        minLength: 2, maxLength: 32

### Beta Claude Tag Setting Sources

- `BetaClaudeTagSettingSources object`

  For each setting, the settings level its value in `settings` comes from. Without `include_inherited`, a setting the channel or workspace stores has a source that names the channel or workspace itself, and one it does not store has null, or an empty list for `instructions`. With `include_inherited=true` no member is null: a value that no settings level sets has the source `default`.

  - `enabled: BetaClaudeTagSettingSource or null`

    The settings level `enabled` comes from.

    - `BetaClaudeTagSlackChannelSettingSource object`

      The value comes from the addressed Slack channel itself.

      - `type: "slack_channel"`

      - `slack_channel_id: string`

        The channel's identifier, starting with `slch_`.

    - `BetaClaudeTagSlackWorkspaceSettingSource object`

      The value comes from a Slack workspace of the organization.

      - `type: "slack_workspace"`

      - `slack_workspace_id: string`

        The workspace's identifier, starting with `slws_`.

    - `BetaClaudeTagSlackParentChannelSettingSource object`

      The value comes from the channel that a code channel was started from. A parent channel contributes `instructions` and `environment_id` only.

      - `type: "slack_parent_channel"`

      - `slack_channel_id: string`

        The parent channel's identifier, starting with `slch_`.

    - `BetaClaudeTagSlackDefaultSettingSource object`

      The value comes from the organization's Slack defaults, which have no identifier.

      - `type: "slack_default"`

    - `BetaClaudeTagDefaultSettingSource object`

      No settings level sets a value, and the built-in default applies.

      - `type: "default"`

    - `BetaClaudeTagSlackGridChannelSettingSource object`

      The value comes from the addressed channel as it is set up under another workspace of its Enterprise Grid: a channel shared across the Grid keeps one Slack channel identifier in every workspace that sees it.

      - `type: "slack_grid_channel"`

      - `slack: BetaClaudeTagSlackChannelIdentifiers`

        Slack's own identifiers for the channel under that other workspace.

        - `channel_id: string`

          Slack's identifier for the channel, starting with `C` or `G`, such as `C0456EFGH`.

          minLength: 2, maxLength: 32

        - `workspace_id: string`

          Slack's identifier for the workspace the channel is in, starting with `T`, such as `T0123ABCD`.

          minLength: 2, maxLength: 32

  - `environment_id: BetaClaudeTagSettingSource or null`

    The settings level `environment_id` comes from.

  - `guest_policy: BetaClaudeTagSettingSource or null`

    The settings level `guest_policy` comes from.

  - `instructions: array of BetaClaudeTagSettingSource`

    Every settings level that contributes text to `instructions`, broadest first, in the order their text is joined. Empty when none does.

    - `BetaClaudeTagSlackChannelSettingSource object`

      The value comes from the addressed Slack channel itself.

    - `BetaClaudeTagSlackWorkspaceSettingSource object`

      The value comes from a Slack workspace of the organization.

    - `BetaClaudeTagSlackParentChannelSettingSource object`

      The value comes from the channel that a code channel was started from. A parent channel contributes `instructions` and `environment_id` only.

    - `BetaClaudeTagSlackDefaultSettingSource object`

      The value comes from the organization's Slack defaults, which have no identifier.

    - `BetaClaudeTagDefaultSettingSource object`

      No settings level sets a value, and the built-in default applies.

    - `BetaClaudeTagSlackGridChannelSettingSource object`

      The value comes from the addressed channel as it is set up under another workspace of its Enterprise Grid: a channel shared across the Grid keeps one Slack channel identifier in every workspace that sees it.

  - `model: BetaClaudeTagSettingSource or null`

    The settings level `model` comes from.

  - `reply_mode: BetaClaudeTagSettingSource or null`

    The settings level `reply_mode` comes from: the channel when it stores one. With `include_inherited=true` and no stored mode it is `default`.

### Beta Claude Tag Settings

- `BetaClaudeTagSettings object`

  Claude Tag settings. Without `include_inherited`, a setting that is null is not set on the settings level and is inherited. With it, `enabled` and `guest_policy` are never null, `instructions`, `model` and `environment_id` are null when no settings level sets them, and `reply_mode` is null unless the channel itself stores one.

  - `enabled: boolean or null`

    Whether Claude is on. The nearest settings level that sets it decides.

  - `environment_id: string or null`

    The environment Claude's sessions run in, starting with `env_`, or the identifier of a self-hosted runner pool, starting with `ccpool_`. The nearest settings level that sets it decides.

  - `guest_policy: BetaClaudeTagGuestPolicy or null`

    What Claude does in a channel while a Slack guest is in it. The nearest settings level that sets it decides.

    - `BetaClaudeTagGuestPolicyAllow object`

      Claude answers in the channel.

      - `type: "allow"`

    - `BetaClaudeTagGuestPolicyRestrict object`

      Claude does not answer in the channel.

      - `type: "restrict"`

    - `BetaClaudeTagGuestPolicyChannelOnly object`

      Claude answers with only the Bundles attached to the channel itself.

      - `type: "channel_only"`

  - `instructions: string or null`

    Instructions for Claude. Instructions add up: the text of every settings level that sets it is joined, broadest first.

  - `model: string or null`

    The model Claude uses: a model identifier or the name of a model line. The nearest settings level that sets it decides. When none does, Claude uses the product's default model.

  - `reply_mode: BetaClaudeTagReplyMode or null`

    How Claude takes part in the channel. Only a channel stores one, and no settings level passes one on, so it is always null on a workspace. Null on a channel means the channel stores none yet: Claude then follows the reply mode chosen in Slack, if one was, else `automatic`. A stored reply mode can be changed but never cleared.

    - `BetaClaudeTagReplyModeAutomatic object`

      Claude reads along and joins in when it can help, and pauses on its own in quiet or busy channels.

      - `type: "automatic"`

    - `BetaClaudeTagReplyModeMentionOnly object`

      Claude replies only when it is @-mentioned.

      - `type: "mention_only"`

    - `BetaClaudeTagReplyModeAlwaysAwake object`

      Like `automatic`, but Claude never pauses on its own. Available where it is enabled for the channel.

      - `type: "always_awake"`

    - `BetaClaudeTagReplyModeThread object`

      Every new top-level message in the channel gets its own reply from Claude, in a thread under it. Available where it is enabled for the channel, and only once Claude has been used in the channel.

      - `type: "thread"`

### Beta Claude Tag Settings Create

- `BetaClaudeTagSettingsCreate object`

  The settings in a request that sets a Slack channel up. A setting left out is not set. A setting sent as null is cleared.

  - `enabled: optional boolean or null`

    Whether Claude is on. `true` on a channel turns Claude on in it even when its workspace stores `false`. Null clears it.

  - `environment_id: optional string or null`

    The environment Claude's sessions run in: the identifier of an active environment of the organization, starting with `env_`, or of a self-hosted runner pool of the organization that every member may use, starting with `ccpool_`. Null clears it.

    minLength: 1, maxLength: 64

  - `guest_policy: optional BetaClaudeTagGuestPolicy or null`

    What Claude does in a channel while a Slack guest is in it. Null clears it.

    - `BetaClaudeTagGuestPolicyAllow object`

      Claude answers in the channel.

      - `type: "allow"`

    - `BetaClaudeTagGuestPolicyRestrict object`

      Claude does not answer in the channel.

      - `type: "restrict"`

    - `BetaClaudeTagGuestPolicyChannelOnly object`

      Claude answers with only the Bundles attached to the channel itself.

      - `type: "channel_only"`

  - `instructions: optional string or null`

    Instructions for Claude, up to 8,192 characters after leading and trailing white space is trimmed. Null or blank text clears them.

  - `model: optional string or null`

    The model Claude uses: the identifier of a model, or the name of a model line, that the organization is entitled to for Claude Tag. Null clears it.

    minLength: 1, maxLength: 128

  - `reply_mode: optional BetaClaudeTagReplyMode or null`

    How Claude takes part in the channel: `automatic`, `mention_only`, `always_awake` or `thread`. Only a channel takes one: an update of a workspace that sends a value is refused, and one that sends null changes nothing. Null never clears it: sent to a channel that stores none it changes nothing, and sent to a channel that stores one it is refused, because a stored reply mode can be changed but never cleared; a caller that wants Claude's default behavior sends `automatic`.

    - `BetaClaudeTagReplyModeAutomatic object`

      Claude reads along and joins in when it can help, and pauses on its own in quiet or busy channels.

      - `type: "automatic"`

    - `BetaClaudeTagReplyModeMentionOnly object`

      Claude replies only when it is @-mentioned.

      - `type: "mention_only"`

    - `BetaClaudeTagReplyModeAlwaysAwake object`

      Like `automatic`, but Claude never pauses on its own. Available where it is enabled for the channel.

      - `type: "always_awake"`

    - `BetaClaudeTagReplyModeThread object`

      Every new top-level message in the channel gets its own reply from Claude, in a thread under it. Available where it is enabled for the channel, and only once Claude has been used in the channel.

      - `type: "thread"`

### Beta Claude Tag Settings Update

- `BetaClaudeTagSettingsUpdate object`

  The settings to change. A setting left out is unchanged. A setting sent as null is cleared, so it is inherited.

  - `enabled: optional boolean or null`

    Whether Claude is on. `true` on a channel turns Claude on in it even when its workspace stores `false`. Null clears it.

  - `environment_id: optional string or null`

    The environment Claude's sessions run in: the identifier of an active environment of the organization, starting with `env_`, or of a self-hosted runner pool of the organization that every member may use, starting with `ccpool_`. Null clears it.

    minLength: 1, maxLength: 64

  - `guest_policy: optional BetaClaudeTagGuestPolicy or null`

    What Claude does in a channel while a Slack guest is in it. Null clears it.

    - `BetaClaudeTagGuestPolicyAllow object`

      Claude answers in the channel.

      - `type: "allow"`

    - `BetaClaudeTagGuestPolicyRestrict object`

      Claude does not answer in the channel.

      - `type: "restrict"`

    - `BetaClaudeTagGuestPolicyChannelOnly object`

      Claude answers with only the Bundles attached to the channel itself.

      - `type: "channel_only"`

  - `instructions: optional string or null`

    Instructions for Claude, up to 8,192 characters after leading and trailing white space is trimmed. Null or blank text clears them.

  - `model: optional string or null`

    The model Claude uses: the identifier of a model, or the name of a model line, that the organization is entitled to for Claude Tag. Null clears it.

    minLength: 1, maxLength: 128

  - `reply_mode: optional BetaClaudeTagReplyMode or null`

    How Claude takes part in the channel: `automatic`, `mention_only`, `always_awake` or `thread`. Only a channel takes one: an update of a workspace that sends a value is refused, and one that sends null changes nothing. Null never clears it: sent to a channel that stores none it changes nothing, and sent to a channel that stores one it is refused, because a stored reply mode can be changed but never cleared; a caller that wants Claude's default behavior sends `automatic`.

    - `BetaClaudeTagReplyModeAutomatic object`

      Claude reads along and joins in when it can help, and pauses on its own in quiet or busy channels.

      - `type: "automatic"`

    - `BetaClaudeTagReplyModeMentionOnly object`

      Claude replies only when it is @-mentioned.

      - `type: "mention_only"`

    - `BetaClaudeTagReplyModeAlwaysAwake object`

      Like `automatic`, but Claude never pauses on its own. Available where it is enabled for the channel.

      - `type: "always_awake"`

    - `BetaClaudeTagReplyModeThread object`

      Every new top-level message in the channel gets its own reply from Claude, in a thread under it. Available where it is enabled for the channel, and only once Claude has been used in the channel.

      - `type: "thread"`

### Beta Claude Tag Slack Channel Identifiers

- `BetaClaudeTagSlackChannelIdentifiers object`

  The identifiers Slack shows for a channel. They are Slack's own, not identifiers of this API.

  - `channel_id: string`

    Slack's identifier for the channel, starting with `C` or `G`, such as `C0456EFGH`.

    minLength: 2, maxLength: 32

  - `workspace_id: string`

    Slack's identifier for the workspace the channel is in, starting with `T`, such as `T0123ABCD`.

    minLength: 2, maxLength: 32

### Beta Claude Tag Slack Channel Setting Source

- `BetaClaudeTagSlackChannelSettingSource object`

  The value comes from the addressed Slack channel itself.

  - `type: "slack_channel"`

  - `slack_channel_id: string`

    The channel's identifier, starting with `slch_`.

### Beta Claude Tag Slack Default Setting Source

- `BetaClaudeTagSlackDefaultSettingSource object`

  The value comes from the organization's Slack defaults, which have no identifier.

  - `type: "slack_default"`

### Beta Claude Tag Slack Grid Channel Setting Source

- `BetaClaudeTagSlackGridChannelSettingSource object`

  The value comes from the addressed channel as it is set up under another workspace of its Enterprise Grid: a channel shared across the Grid keeps one Slack channel identifier in every workspace that sees it.

  - `type: "slack_grid_channel"`

  - `slack: BetaClaudeTagSlackChannelIdentifiers`

    Slack's own identifiers for the channel under that other workspace.

    - `channel_id: string`

      Slack's identifier for the channel, starting with `C` or `G`, such as `C0456EFGH`.

      minLength: 2, maxLength: 32

    - `workspace_id: string`

      Slack's identifier for the workspace the channel is in, starting with `T`, such as `T0123ABCD`.

      minLength: 2, maxLength: 32

### Beta Claude Tag Slack Parent Channel Setting Source

- `BetaClaudeTagSlackParentChannelSettingSource object`

  The value comes from the channel that a code channel was started from. A parent channel contributes `instructions` and `environment_id` only.

  - `type: "slack_parent_channel"`

  - `slack_channel_id: string`

    The parent channel's identifier, starting with `slch_`.

### Beta Claude Tag Slack Workspace Identifiers

- `BetaClaudeTagSlackWorkspaceIdentifiers object`

  The identifier Slack shows for a workspace. It is Slack's own, not an identifier of this API.

  - `workspace_id: string`

    Slack's identifier for the workspace, starting with `T`, such as `T0123ABCD`.

### Beta Claude Tag Slack Workspace Setting Source

- `BetaClaudeTagSlackWorkspaceSettingSource object`

  The value comes from a Slack workspace of the organization.

  - `type: "slack_workspace"`

  - `slack_workspace_id: string`

    The workspace's identifier, starting with `slws_`.

### Beta Claude Tag Writes Not Enabled Error Details

- `BetaClaudeTagWritesNotEnabledErrorDetails object`

  - `error_code: "claude_tag_writes_not_enabled"`

### Beta Compliance Configuration Restricted Error Details

- `BetaComplianceConfigurationRestrictedErrorDetails object`

  - `error_code: "compliance_configuration_restricted"`

### Beta Domain Already Exists Error Details

- `BetaDomainAlreadyExistsErrorDetails object`

  - `domain_id: string`

    That Bundle Domain's identifier, starting with `apr_`.

  - `error_code: "domain_already_exists"`

### Beta Domain Limit Exceeded Error Details

- `BetaDomainLimitExceededErrorDetails object`

  - `error_code: "domain_limit_exceeded"`

### Beta Domain Read Only Error Details

- `BetaDomainReadOnlyErrorDetails object`

  - `error_code: "domain_read_only"`

### Beta Organization Level Scoped API Key Required Error Details

- `BetaOrganizationLevelScopedAPIKeyRequiredErrorDetails object`

  - `error_code: "organization_level_scoped_api_key_required"`

### Beta Plugin Limit Exceeded Error Details

- `BetaPluginLimitExceededErrorDetails object`

  - `error_code: "plugin_limit_exceeded"`

### Beta Plugin Not Available Error Details

- `BetaPluginNotAvailableErrorDetails object`

  - `error_code: "plugin_not_available"`

  - `plugin_ids: array of string`

    Each identifier of the request that names no Plugin available to the organization, in the order sent.

### Beta Repository Limit Exceeded Error Details

- `BetaRepositoryLimitExceededErrorDetails object`

  - `error_code: "repository_limit_exceeded"`

### Beta Repository Not Available Error Details

- `BetaRepositoryNotAvailableErrorDetails object`

  - `error_code: "repository_not_available"`

  - `repositories: array of string`

    Each such entry as sent, in the order sent.

### Beta Repository Read Only Error Details

- `BetaRepositoryReadOnlyErrorDetails object`

  - `error_code: "repository_read_only"`

  - `repositories: array of string`

    Each such entry as sent, in the order sent.

### Beta Repository Renamed Error Details

- `BetaRepositoryRenamedErrorDetails object`

  - `current_names: map[string]`

    Each such entry as sent, mapped to the repository's current entry.

  - `error_code: "repository_renamed"`

### Beta Repository Writable Error Details

- `BetaRepositoryWritableErrorDetails object`

  - `error_code: "repository_writable"`

  - `repositories: array of string`

    Each such entry as sent, in the order sent.

### Beta Slack Channel Set Up Environment Not Found Error Details

- `BetaSlackChannelSetUpEnvironmentNotFoundErrorDetails object`

  - `error_code: "slack_channel_set_up_environment_not_found"`

  - `slack_channel_id: string`

    The identifier of the channel the request set up, starting with `slch_`.

### Beta Slack Channel Set Up Settings Conflict Error Details

- `BetaSlackChannelSetUpSettingsConflictErrorDetails object`

  - `error_code: "slack_channel_set_up_settings_conflict"`

    A stable code that names the cause.

  - `slack_channel_id: string`

    The identifier of the channel the request set up, starting with `slch_`.

### Beta Slack Channel Set Up Settings Refused Error Details

- `BetaSlackChannelSetUpSettingsRefusedErrorDetails object`

  - `error_code: "slack_channel_set_up_settings_refused"`

    A stable code that names the cause.

  - `slack_channel_id: string`

    The identifier of the channel the request set up, starting with `slch_`.

## Errors

### bundle_attachment_not_supported

HTTP status 400

- `error_code: "bundle_attachment_not_supported"`

  The Bundle has an attachment this API does not support editing, so the Bundle can be changed only in claude.ai.

  - `details: BetaBundleAttachmentNotSupportedErrorDetails`

    - `error_code: "bundle_attachment_not_supported"`

### bundle_limit_exceeded

HTTP status 400

- `error_code: "bundle_limit_exceeded"`

  The organization has reached the limit on Bundles.

  - `details: BetaBundleLimitExceededErrorDetails`

    - `error_code: "bundle_limit_exceeded"`

### bundle_on_call

HTTP status 400

- `error_code: "bundle_on_call"`

  This Bundle is managed in claude.ai and can't be changed through the API.

  - `details: BetaBundleOnCallErrorDetails`

    - `error_code: "bundle_on_call"`

### domain_limit_exceeded

HTTP status 400

- `error_code: "domain_limit_exceeded"`

  The Bundle holds as many Bundle Domains as it can. Only a create returns this.

  - `details: BetaDomainLimitExceededErrorDetails`

    - `error_code: "domain_limit_exceeded"`

### domain_read_only

HTTP status 400

- `error_code: "domain_read_only"`

  The Bundle Domain is read-only.

  - `details: BetaDomainReadOnlyErrorDetails`

    - `error_code: "domain_read_only"`

### plugin_limit_exceeded

HTTP status 400

- `error_code: "plugin_limit_exceeded"`

  The update adds an entry, and the list would hold more distinct entries than the limit.

  - `details: BetaPluginLimitExceededErrorDetails`

    - `error_code: "plugin_limit_exceeded"`

### plugin_not_available

HTTP status 400

- `error_code: "plugin_not_available"`

  The update adds a Plugin that is not available to the organization.

  - `details: BetaPluginNotAvailableErrorDetails`

    - `error_code: "plugin_not_available"`

    - `plugin_ids: array of string`

      Each identifier of the request that names no Plugin available to the organization, in the order sent.

### repository_limit_exceeded

HTTP status 400

- `error_code: "repository_limit_exceeded"`

  The update adds an entry, and the request or the Bundle would hold more than the limit.

  - `details: BetaRepositoryLimitExceededErrorDetails`

    - `error_code: "repository_limit_exceeded"`

### repository_not_available

HTTP status 400

- `error_code: "repository_not_available"`

  An added entry names nothing available to the organization.

  - `details: BetaRepositoryNotAvailableErrorDetails`

    - `error_code: "repository_not_available"`

    - `repositories: array of string`

      Each such entry as sent, in the order sent.

### repository_read_only

HTTP status 400

- `error_code: "repository_read_only"`

  An added entry of `repositories` would raise read-only access that the Bundle grants, and the request leaves `read_only_repositories` out.

  - `details: BetaRepositoryReadOnlyErrorDetails`

    - `error_code: "repository_read_only"`

    - `repositories: array of string`

      Each such entry as sent, in the order sent.

### repository_renamed

HTTP status 400

- `error_code: "repository_renamed"`

  An added entry is a former name of a repository that is available to the organization.

  - `details: BetaRepositoryRenamedErrorDetails`

    - `current_names: map[string]`

      Each such entry as sent, mapped to the repository's current entry.

    - `error_code: "repository_renamed"`

### repository_writable

HTTP status 400

- `error_code: "repository_writable"`

  An added entry of `read_only_repositories` names a repository that the Bundle grants write access to, and the request leaves `repositories` out.

  - `details: BetaRepositoryWritableErrorDetails`

    - `error_code: "repository_writable"`

    - `repositories: array of string`

      Each such entry as sent, in the order sent.

### slack_channel_set_up_settings_refused

HTTP status 400

- `error_code: "slack_channel_set_up_settings_refused"`

  The request set the channel up, and `settings` was then refused. The channel stays set up with every setting unset.

  - `details: BetaSlackChannelSetUpSettingsRefusedErrorDetails`

    - `error_code: "slack_channel_set_up_settings_refused"`

      A stable code that names the cause.

    - `slack_channel_id: string`

      The identifier of the channel the request set up, starting with `slch_`.

### api_key_scope_missing

HTTP status 403

- `error_code: "api_key_scope_missing"`

  The API key lacks the scope the request needs: `read:claude_tag` for a read, `write:claude_tag` for a change.

  - `details: BetaAPIKeyScopeMissingErrorDetails`

    - `error_code: "api_key_scope_missing"`

### claude_tag_credentials_not_enabled

HTTP status 403

- `error_code: "claude_tag_credentials_not_enabled"`

  Bundle Credentials are not enabled for the organization. An organization owner can delete the credential in claude.ai.

  - `details: BetaClaudeTagCredentialsNotEnabledErrorDetails`

    - `error_code: "claude_tag_credentials_not_enabled"`

### claude_tag_writes_not_enabled

HTTP status 403

- `error_code: "claude_tag_writes_not_enabled"`

  Changes through the Claude Tag API are not enabled for the organization.

  - `details: BetaClaudeTagWritesNotEnabledErrorDetails`

    - `error_code: "claude_tag_writes_not_enabled"`

### compliance_configuration_restricted

HTTP status 403

- `error_code: "compliance_configuration_restricted"`

  The organization's compliance configuration does not let Claude Tag store anything new.

  - `details: BetaComplianceConfigurationRestrictedErrorDetails`

    - `error_code: "compliance_configuration_restricted"`

### organization_level_scoped_api_key_required

HTTP status 403

- `error_code: "organization_level_scoped_api_key_required"`

  The credential is not a scoped API key that is bound at the organization level.

  - `details: BetaOrganizationLevelScopedAPIKeyRequiredErrorDetails`

    - `error_code: "organization_level_scoped_api_key_required"`

### slack_channel_set_up_environment_not_found

HTTP status 404

- `error_code: "slack_channel_set_up_environment_not_found"`

  `settings.environment_id` names no Environment within the organization's reach, and the request had set the channel up by then. The channel stays set up with every setting unset.

  - `details: BetaSlackChannelSetUpEnvironmentNotFoundErrorDetails`

    - `error_code: "slack_channel_set_up_environment_not_found"`

    - `slack_channel_id: string`

      The identifier of the channel the request set up, starting with `slch_`.

### domain_already_exists

HTTP status 409

- `error_code: "domain_already_exists"`

  Another Bundle Domain of the Bundle has the same `match` and `action`.

  - `details: BetaDomainAlreadyExistsErrorDetails`

    - `domain_id: string`

      That Bundle Domain's identifier, starting with `apr_`.

    - `error_code: "domain_already_exists"`

### slack_channel_set_up_settings_conflict

HTTP status 409

- `error_code: "slack_channel_set_up_settings_conflict"`

  The request set the channel up, and something else then changed the channel or removed it. Nothing of `settings` was stored.

  - `details: BetaSlackChannelSetUpSettingsConflictErrorDetails`

    - `error_code: "slack_channel_set_up_settings_conflict"`

      A stable code that names the cause.

    - `slack_channel_id: string`

      The identifier of the channel the request set up, starting with `slch_`.

## Claude Tag › Slack Channels

### Set Up Slack Channel

**POST** `/v1/organizations/claude_tag/slack_channels`

Set a Slack channel up for Claude Tag and return it with its identifier. If the channel is already set up, whether in claude.ai, by Claude's first use in it or by an earlier request, the existing channel is returned, so the request can be repeated. `settings`, when sent, is applied as an update applies it. Before a channel is set up, Claude's Slack app confirms with Slack that the channel is in the workspace, is not archived and is visible to the app; a channel that fails the confirmation returns 404. Setting the channel up and applying `settings` are two steps: when the second is refused, the response is the refusal, the channel stays set up with every setting unset, and the error's `details.slack_channel_id` holds the channel's identifier.

#### Headers

- `"anthropic-version": optional string`

  The version of the Claude API you want to use.

  Read more about versioning and our version history [here](https://platform.claude.com/docs/en/api/versioning?sdk=http).

- `"anthropic-beta": optional array of AnthropicBeta`

  This endpoint is in beta: requests must send `experimental-claude-tag-2026-10-21` in this header.

  - `string`

  - `"computer-use-2024-10-22"`

  - `"computer-use-2025-01-24"`

  - `"output-128k-2025-02-19"`

  - `"mcp-client-2025-04-04"`

  - `"mcp-client-2025-11-20"`

  - `"dev-full-thinking-2025-05-14"`

  - `"interleaved-thinking-2025-05-14"`

  - `"code-execution-2025-05-22"`

  - `"context-1m-2025-08-07"`

  - `"context-management-2025-06-27"`

  - `"model-context-window-exceeded-2025-08-26"`

  - `"fast-mode-2026-02-01"`

  - `"output-300k-2026-03-24"`

  - `"user-profiles-2026-03-24"`

  - `"user-profiles-2026-08-18"`

  - `"user-profiles-2026-09-04"`

  - `"advisor-tool-2026-03-01"`

  - `"managed-agents-2026-04-01"`

  - `"dreaming-2026-04-21"`

  - `"thinking-token-count-2026-05-13"`

  - `"server-side-fallback-2026-06-01"`

  - `"server-side-fallback-2026-07-01"`

  - `"fallback-credit-2026-06-01"`

  - `"fallback-credit-2026-07-01"`

  - `"agent-memory-2026-07-22"`

  - `"mid-conversation-tool-changes-2026-07-01"`

  - `"compact-2026-01-12"`

  - `"computer-use-2025-11-24"`

  - `"mcp-tunnels-2026-06-22"`

  - `"structured-outputs-2025-11-13"`

  - `"task-budgets-2026-03-13"`

  - `"thinking-display-updates-2026-08-18"`

  - `"mid-conversation-output-config-2026-07-01"`

  - `"thinking-binding-controls-2026-08-01"`

  - `"mid-conversation-system-clear-at-2026-08-21"`

  - `"compact-2026-09-04"`

  - `"inline-tools-2026-09-15"`

  - `"mcp-client-2026-09-15"`

  - `"ce-plugins-2026-09-01"`

  - `"spend-limit-reads-2026-09-26"`

  - `"telemetry-destinations-2026-08-11"`

  - `"webhooks-2026-10-07"`

  - `"admin-user-sign-out-2026-10-08"`

  - `"message-threads-2026-08-12"`

  - `"analytics-usage-cost-2026-08-24"`

  - `"experimental-claude-tag-2026-10-21"`

  - `"admin-ip-allowlist-2026-10-22"`

  - `"ce-claude-code-managed-settings-2026-10-06"`

  - `"ce-connectors-2026-09-16"`

  - `"ce-project-tags-2026-10-09"`

  - `"efs-2026-10-01"`

  - `"google-managed-data-controls-2026-09-01"`

  - `"mcp-client-2026-11-21"`

  - `"platform-efs-attestation-2026-11-05"`

  - `"resumption-2026-10-08"`

  - `"thinking-display-titles-2026-12-01"`

  - `"user-profiles-billing-2026-10-01"`

#### Body parameters

- `slack: BetaClaudeTagSlackChannelIdentifiers`

  Slack's own identifiers for the channel to set up. The organization must own the workspace.

  - `channel_id: string`

    Slack's identifier for the channel, starting with `C` or `G`, such as `C0456EFGH`.

    minLength: 2, maxLength: 32

  - `workspace_id: string`

    Slack's identifier for the workspace the channel is in, starting with `T`, such as `T0123ABCD`.

    minLength: 2, maxLength: 32

- `settings: optional BetaClaudeTagSettingsCreate`

  Settings to store on the channel, applied as Update Slack Channel applies them.

  - `enabled: optional boolean or null`

    Whether Claude is on. `true` on a channel turns Claude on in it even when its workspace stores `false`. Null clears it.

  - `environment_id: optional string or null`

    The environment Claude's sessions run in: the identifier of an active environment of the organization, starting with `env_`, or of a self-hosted runner pool of the organization that every member may use, starting with `ccpool_`. Null clears it.

    minLength: 1, maxLength: 64

  - `guest_policy: optional BetaClaudeTagGuestPolicy or null`

    What Claude does in a channel while a Slack guest is in it. Null clears it.

    - `BetaClaudeTagGuestPolicyAllow object`

      Claude answers in the channel.

      - `type: "allow"`

    - `BetaClaudeTagGuestPolicyRestrict object`

      Claude does not answer in the channel.

      - `type: "restrict"`

    - `BetaClaudeTagGuestPolicyChannelOnly object`

      Claude answers with only the Bundles attached to the channel itself.

      - `type: "channel_only"`

  - `instructions: optional string or null`

    Instructions for Claude, up to 8,192 characters after leading and trailing white space is trimmed. Null or blank text clears them.

  - `model: optional string or null`

    The model Claude uses: the identifier of a model, or the name of a model line, that the organization is entitled to for Claude Tag. Null clears it.

    minLength: 1, maxLength: 128

  - `reply_mode: optional BetaClaudeTagReplyMode or null`

    How Claude takes part in the channel: `automatic`, `mention_only`, `always_awake` or `thread`. Only a channel takes one: an update of a workspace that sends a value is refused, and one that sends null changes nothing. Null never clears it: sent to a channel that stores none it changes nothing, and sent to a channel that stores one it is refused, because a stored reply mode can be changed but never cleared; a caller that wants Claude's default behavior sends `automatic`.

    - `BetaClaudeTagReplyModeAutomatic object`

      Claude reads along and joins in when it can help, and pauses on its own in quiet or busy channels.

      - `type: "automatic"`

    - `BetaClaudeTagReplyModeMentionOnly object`

      Claude replies only when it is @-mentioned.

      - `type: "mention_only"`

    - `BetaClaudeTagReplyModeAlwaysAwake object`

      Like `automatic`, but Claude never pauses on its own. Available where it is enabled for the channel.

      - `type: "always_awake"`

    - `BetaClaudeTagReplyModeThread object`

      Every new top-level message in the channel gets its own reply from Claude, in a thread under it. Available where it is enabled for the channel, and only once Claude has been used in the channel.

      - `type: "thread"`

#### Returns

- `BetaClaudeTagSlackChannel object`

  A Slack channel set up for Claude Tag, with the settings it stores or, with `include_inherited`, the settings that apply in it.

  - `type: "slack_channel"`

  - `id: string`

    The channel's identifier. Starts with `slch_`. It does not change for as long as the channel is set up, with one exception: a channel that is not configured can get a new one. A channel that is removed and set up again also has a new one. The old one keeps returning 404; look the channel up by its Slack identifiers for the new one.

  - `created_at: string`

    Time the channel was set up, by whichever route. It does not change for as long as `id` does not.

    format: date-time

  - `settings: BetaClaudeTagSettings`

    What the channel itself stores or, with `include_inherited`, what applies in it. `sources` says which.

    - `enabled: boolean or null`

      Whether Claude is on. The nearest settings level that sets it decides.

    - `environment_id: string or null`

      The environment Claude's sessions run in, starting with `env_`, or the identifier of a self-hosted runner pool, starting with `ccpool_`. The nearest settings level that sets it decides.

    - `guest_policy: BetaClaudeTagGuestPolicy or null`

      What Claude does in a channel while a Slack guest is in it. The nearest settings level that sets it decides.

      - `BetaClaudeTagGuestPolicyAllow object`

        Claude answers in the channel.

        - `type: "allow"`

      - `BetaClaudeTagGuestPolicyRestrict object`

        Claude does not answer in the channel.

        - `type: "restrict"`

      - `BetaClaudeTagGuestPolicyChannelOnly object`

        Claude answers with only the Bundles attached to the channel itself.

        - `type: "channel_only"`

    - `instructions: string or null`

      Instructions for Claude. Instructions add up: the text of every settings level that sets it is joined, broadest first.

    - `model: string or null`

      The model Claude uses: a model identifier or the name of a model line. The nearest settings level that sets it decides. When none does, Claude uses the product's default model.

    - `reply_mode: BetaClaudeTagReplyMode or null`

      How Claude takes part in the channel. Only a channel stores one, and no settings level passes one on, so it is always null on a workspace. Null on a channel means the channel stores none yet: Claude then follows the reply mode chosen in Slack, if one was, else `automatic`. A stored reply mode can be changed but never cleared.

      - `BetaClaudeTagReplyModeAutomatic object`

        Claude reads along and joins in when it can help, and pauses on its own in quiet or busy channels.

        - `type: "automatic"`

      - `BetaClaudeTagReplyModeMentionOnly object`

        Claude replies only when it is @-mentioned.

        - `type: "mention_only"`

      - `BetaClaudeTagReplyModeAlwaysAwake object`

        Like `automatic`, but Claude never pauses on its own. Available where it is enabled for the channel.

        - `type: "always_awake"`

      - `BetaClaudeTagReplyModeThread object`

        Every new top-level message in the channel gets its own reply from Claude, in a thread under it. Available where it is enabled for the channel, and only once Claude has been used in the channel.

        - `type: "thread"`

  - `slack: BetaClaudeTagSlackChannelIdentifiers`

    Slack's own identifiers for the channel.

    - `channel_id: string`

      Slack's identifier for the channel, starting with `C` or `G`, such as `C0456EFGH`.

      minLength: 2, maxLength: 32

    - `workspace_id: string`

      Slack's identifier for the workspace the channel is in, starting with `T`, such as `T0123ABCD`.

      minLength: 2, maxLength: 32

  - `sources: BetaClaudeTagSettingSources`

    For each setting, the settings level its value in `settings` comes from.

    - `enabled: BetaClaudeTagSettingSource or null`

      The settings level `enabled` comes from.

      - `BetaClaudeTagSlackChannelSettingSource object`

        The value comes from the addressed Slack channel itself.

        - `type: "slack_channel"`

        - `slack_channel_id: string`

          The channel's identifier, starting with `slch_`.

      - `BetaClaudeTagSlackWorkspaceSettingSource object`

        The value comes from a Slack workspace of the organization.

        - `type: "slack_workspace"`

        - `slack_workspace_id: string`

          The workspace's identifier, starting with `slws_`.

      - `BetaClaudeTagSlackParentChannelSettingSource object`

        The value comes from the channel that a code channel was started from. A parent channel contributes `instructions` and `environment_id` only.

        - `type: "slack_parent_channel"`

        - `slack_channel_id: string`

          The parent channel's identifier, starting with `slch_`.

      - `BetaClaudeTagSlackDefaultSettingSource object`

        The value comes from the organization's Slack defaults, which have no identifier.

        - `type: "slack_default"`

      - `BetaClaudeTagDefaultSettingSource object`

        No settings level sets a value, and the built-in default applies.

        - `type: "default"`

      - `BetaClaudeTagSlackGridChannelSettingSource object`

        The value comes from the addressed channel as it is set up under another workspace of its Enterprise Grid: a channel shared across the Grid keeps one Slack channel identifier in every workspace that sees it.

        - `type: "slack_grid_channel"`

        - `slack: BetaClaudeTagSlackChannelIdentifiers`

          Slack's own identifiers for the channel under that other workspace.

    - `environment_id: BetaClaudeTagSettingSource or null`

      The settings level `environment_id` comes from.

    - `guest_policy: BetaClaudeTagSettingSource or null`

      The settings level `guest_policy` comes from.

    - `instructions: array of BetaClaudeTagSettingSource`

      Every settings level that contributes text to `instructions`, broadest first, in the order their text is joined. Empty when none does.

      - `BetaClaudeTagSlackChannelSettingSource object`

        The value comes from the addressed Slack channel itself.

      - `BetaClaudeTagSlackWorkspaceSettingSource object`

        The value comes from a Slack workspace of the organization.

      - `BetaClaudeTagSlackParentChannelSettingSource object`

        The value comes from the channel that a code channel was started from. A parent channel contributes `instructions` and `environment_id` only.

      - `BetaClaudeTagSlackDefaultSettingSource object`

        The value comes from the organization's Slack defaults, which have no identifier.

      - `BetaClaudeTagDefaultSettingSource object`

        No settings level sets a value, and the built-in default applies.

      - `BetaClaudeTagSlackGridChannelSettingSource object`

        The value comes from the addressed channel as it is set up under another workspace of its Enterprise Grid: a channel shared across the Grid keeps one Slack channel identifier in every workspace that sees it.

    - `model: BetaClaudeTagSettingSource or null`

      The settings level `model` comes from.

    - `reply_mode: BetaClaudeTagSettingSource or null`

      The settings level `reply_mode` comes from: the channel when it stores one. With `include_inherited=true` and no stored mode it is `default`.

  - `updated_at: string`

    Time Claude Tag's record of the channel last changed. It moves on every change to a setting, and can also move when something no response holds changes, so a later value says to read the channel again, not that a setting changed. Attaching or detaching a Bundle does not by itself move it.

    format: date-time

#### Errors

Any method can also return the general [HTTP errors](https://platform.claude.com/docs/en/api/errors?sdk=http).

Each code below is the value of `error.details.error_code` in the response body.

- `slack_channel_set_up_settings_refused` (HTTP status 400)

  The request set the channel up, and `settings` was then refused. The channel stays set up with every setting unset.

- `api_key_scope_missing` (HTTP status 403)

  The API key lacks the scope the request needs: `read:claude_tag` for a read, `write:claude_tag` for a change.

- `claude_tag_writes_not_enabled` (HTTP status 403)

  Changes through the Claude Tag API are not enabled for the organization.

- `compliance_configuration_restricted` (HTTP status 403)

  The organization's compliance configuration does not let Claude Tag store anything new.

- `organization_level_scoped_api_key_required` (HTTP status 403)

  The credential is not a scoped API key that is bound at the organization level.

- `environment_not_found` (HTTP status 404)

  `settings.environment_id` names no Environment within the organization's reach.

- `slack_channel_set_up_environment_not_found` (HTTP status 404)

  `settings.environment_id` names no Environment within the organization's reach, and the request had set the channel up by then. The channel stays set up with every setting unset.

- `slack_channel_set_up_settings_conflict` (HTTP status 409)

  The request set the channel up, and something else then changed the channel or removed it. Nothing of `settings` was stored.

#### Example

```bash
curl https://api.anthropic.com/v1/organizations/claude_tag/slack_channels \
    -H 'Content-Type: application/json' \
    -H 'anthropic-version: 2026-10-21' \
    -H 'anthropic-beta: experimental-claude-tag-2026-10-21' \
    -H "Authorization: Bearer $ANTHROPIC_API_KEY" \
    -d '{
          "slack": {
            "channel_id": "C0456EFGH",
            "workspace_id": "T0123ABCD"
          },
          "settings": {
            "enabled": true,
            "instructions": "Keep replies short."
          }
        }'
```

##### Response (200)

```json
{
  "id": "id",
  "created_at": "2019-12-27T18:11:19.117Z",
  "settings": {
    "enabled": true,
    "environment_id": "environment_id",
    "guest_policy": {
      "type": "allow"
    },
    "instructions": "instructions",
    "model": "model",
    "reply_mode": {
      "type": "automatic"
    }
  },
  "slack": {
    "channel_id": "C0456EFGH",
    "workspace_id": "T0123ABCD"
  },
  "sources": {
    "enabled": {
      "slack_channel_id": "slack_channel_id",
      "type": "slack_channel"
    },
    "environment_id": {
      "slack_channel_id": "slack_channel_id",
      "type": "slack_channel"
    },
    "guest_policy": {
      "slack_channel_id": "slack_channel_id",
      "type": "slack_channel"
    },
    "instructions": [
      {
        "slack_channel_id": "slack_channel_id",
        "type": "slack_channel"
      }
    ],
    "model": {
      "slack_channel_id": "slack_channel_id",
      "type": "slack_channel"
    },
    "reply_mode": {
      "slack_channel_id": "slack_channel_id",
      "type": "slack_channel"
    }
  },
  "type": "slack_channel",
  "updated_at": "2019-12-27T18:11:19.117Z"
}
```

### List Slack Channels

**GET** `/v1/organizations/claude_tag/slack_channels`

List the set-up Slack channels of one Slack workspace, newest first by `created_at`. A channel that is not set up is not listed: Slack holds the full list of a workspace's channels. Pass `slack_channel_id` as well to look one channel up by its Slack identifiers: `data` then holds that channel, or is empty when it is not set up, and `limit` and `page` are ignored. A workspace that the organization owns only through a Slack Enterprise Grid returns 404 until it is set up. With `include_inherited=true` each channel's `settings` holds what applies in it, and the request fails with 503 rather than resolve against a settings level that could not be read. A `page` cursor resumes only a request with the same `include_inherited`.

#### Query parameters

- `slack_workspace_id: string`

  The Slack workspace whose channels to list: Slack's identifier for it, as in the channel object's `slack.workspace_id`, not the workspace object's `id`.

- `include_inherited: optional boolean`

  When `true`, `settings` holds what applies in each channel once the settings levels above it are taken into account, and every member of `sources` names the level a value comes from. When `false` or left out, `settings` holds what each channel itself stores.

- `limit: optional number`

  Number of items to return per page, between 1 and 100. Defaults to 20.

  format: int32, maximum: 100

- `page: optional string`

  Opaque cursor from a previous response's `next_page`.

- `slack_channel_id: optional string`

  Slack's identifier for one channel of that workspace, as in the channel object's `slack.channel_id`. It is not the channel object's `id`. With it `data` holds that channel alone, or nothing when the channel is not set up.

#### Headers

- `"anthropic-version": optional string`

  The version of the Claude API you want to use.

  Read more about versioning and our version history [here](https://platform.claude.com/docs/en/api/versioning?sdk=http).

- `"anthropic-beta": optional array of AnthropicBeta`

  This endpoint is in beta: requests must send `experimental-claude-tag-2026-10-21` in this header.

  - `string`

  - `"computer-use-2024-10-22"`

  - `"computer-use-2025-01-24"`

  - `"output-128k-2025-02-19"`

  - `"mcp-client-2025-04-04"`

  - `"mcp-client-2025-11-20"`

  - `"dev-full-thinking-2025-05-14"`

  - `"interleaved-thinking-2025-05-14"`

  - `"code-execution-2025-05-22"`

  - `"context-1m-2025-08-07"`

  - `"context-management-2025-06-27"`

  - `"model-context-window-exceeded-2025-08-26"`

  - `"fast-mode-2026-02-01"`

  - `"output-300k-2026-03-24"`

  - `"user-profiles-2026-03-24"`

  - `"user-profiles-2026-08-18"`

  - `"user-profiles-2026-09-04"`

  - `"advisor-tool-2026-03-01"`

  - `"managed-agents-2026-04-01"`

  - `"dreaming-2026-04-21"`

  - `"thinking-token-count-2026-05-13"`

  - `"server-side-fallback-2026-06-01"`

  - `"server-side-fallback-2026-07-01"`

  - `"fallback-credit-2026-06-01"`

  - `"fallback-credit-2026-07-01"`

  - `"agent-memory-2026-07-22"`

  - `"mid-conversation-tool-changes-2026-07-01"`

  - `"compact-2026-01-12"`

  - `"computer-use-2025-11-24"`

  - `"mcp-tunnels-2026-06-22"`

  - `"structured-outputs-2025-11-13"`

  - `"task-budgets-2026-03-13"`

  - `"thinking-display-updates-2026-08-18"`

  - `"mid-conversation-output-config-2026-07-01"`

  - `"thinking-binding-controls-2026-08-01"`

  - `"mid-conversation-system-clear-at-2026-08-21"`

  - `"compact-2026-09-04"`

  - `"inline-tools-2026-09-15"`

  - `"mcp-client-2026-09-15"`

  - `"ce-plugins-2026-09-01"`

  - `"spend-limit-reads-2026-09-26"`

  - `"telemetry-destinations-2026-08-11"`

  - `"webhooks-2026-10-07"`

  - `"admin-user-sign-out-2026-10-08"`

  - `"message-threads-2026-08-12"`

  - `"analytics-usage-cost-2026-08-24"`

  - `"experimental-claude-tag-2026-10-21"`

  - `"admin-ip-allowlist-2026-10-22"`

  - `"ce-claude-code-managed-settings-2026-10-06"`

  - `"ce-connectors-2026-09-16"`

  - `"ce-project-tags-2026-10-09"`

  - `"efs-2026-10-01"`

  - `"google-managed-data-controls-2026-09-01"`

  - `"mcp-client-2026-11-21"`

  - `"platform-efs-attestation-2026-11-05"`

  - `"resumption-2026-10-08"`

  - `"thinking-display-titles-2026-12-01"`

  - `"user-profiles-billing-2026-10-01"`

#### Returns

- `data: array of BetaClaudeTagSlackChannel`

  Channels on this page, newest first.

  - `type: "slack_channel"`

  - `id: string`

    The channel's identifier. Starts with `slch_`. It does not change for as long as the channel is set up, with one exception: a channel that is not configured can get a new one. A channel that is removed and set up again also has a new one. The old one keeps returning 404; look the channel up by its Slack identifiers for the new one.

  - `created_at: string`

    Time the channel was set up, by whichever route. It does not change for as long as `id` does not.

    format: date-time

  - `settings: BetaClaudeTagSettings`

    What the channel itself stores or, with `include_inherited`, what applies in it. `sources` says which.

    - `enabled: boolean or null`

      Whether Claude is on. The nearest settings level that sets it decides.

    - `environment_id: string or null`

      The environment Claude's sessions run in, starting with `env_`, or the identifier of a self-hosted runner pool, starting with `ccpool_`. The nearest settings level that sets it decides.

    - `guest_policy: BetaClaudeTagGuestPolicy or null`

      What Claude does in a channel while a Slack guest is in it. The nearest settings level that sets it decides.

      - `BetaClaudeTagGuestPolicyAllow object`

        Claude answers in the channel.

        - `type: "allow"`

      - `BetaClaudeTagGuestPolicyRestrict object`

        Claude does not answer in the channel.

        - `type: "restrict"`

      - `BetaClaudeTagGuestPolicyChannelOnly object`

        Claude answers with only the Bundles attached to the channel itself.

        - `type: "channel_only"`

    - `instructions: string or null`

      Instructions for Claude. Instructions add up: the text of every settings level that sets it is joined, broadest first.

    - `model: string or null`

      The model Claude uses: a model identifier or the name of a model line. The nearest settings level that sets it decides. When none does, Claude uses the product's default model.

    - `reply_mode: BetaClaudeTagReplyMode or null`

      How Claude takes part in the channel. Only a channel stores one, and no settings level passes one on, so it is always null on a workspace. Null on a channel means the channel stores none yet: Claude then follows the reply mode chosen in Slack, if one was, else `automatic`. A stored reply mode can be changed but never cleared.

      - `BetaClaudeTagReplyModeAutomatic object`

        Claude reads along and joins in when it can help, and pauses on its own in quiet or busy channels.

        - `type: "automatic"`

      - `BetaClaudeTagReplyModeMentionOnly object`

        Claude replies only when it is @-mentioned.

        - `type: "mention_only"`

      - `BetaClaudeTagReplyModeAlwaysAwake object`

        Like `automatic`, but Claude never pauses on its own. Available where it is enabled for the channel.

        - `type: "always_awake"`

      - `BetaClaudeTagReplyModeThread object`

        Every new top-level message in the channel gets its own reply from Claude, in a thread under it. Available where it is enabled for the channel, and only once Claude has been used in the channel.

        - `type: "thread"`

  - `slack: BetaClaudeTagSlackChannelIdentifiers`

    Slack's own identifiers for the channel.

    - `channel_id: string`

      Slack's identifier for the channel, starting with `C` or `G`, such as `C0456EFGH`.

      minLength: 2, maxLength: 32

    - `workspace_id: string`

      Slack's identifier for the workspace the channel is in, starting with `T`, such as `T0123ABCD`.

      minLength: 2, maxLength: 32

  - `sources: BetaClaudeTagSettingSources`

    For each setting, the settings level its value in `settings` comes from.

    - `enabled: BetaClaudeTagSettingSource or null`

      The settings level `enabled` comes from.

      - `BetaClaudeTagSlackChannelSettingSource object`

        The value comes from the addressed Slack channel itself.

        - `type: "slack_channel"`

        - `slack_channel_id: string`

          The channel's identifier, starting with `slch_`.

      - `BetaClaudeTagSlackWorkspaceSettingSource object`

        The value comes from a Slack workspace of the organization.

        - `type: "slack_workspace"`

        - `slack_workspace_id: string`

          The workspace's identifier, starting with `slws_`.

      - `BetaClaudeTagSlackParentChannelSettingSource object`

        The value comes from the channel that a code channel was started from. A parent channel contributes `instructions` and `environment_id` only.

        - `type: "slack_parent_channel"`

        - `slack_channel_id: string`

          The parent channel's identifier, starting with `slch_`.

      - `BetaClaudeTagSlackDefaultSettingSource object`

        The value comes from the organization's Slack defaults, which have no identifier.

        - `type: "slack_default"`

      - `BetaClaudeTagDefaultSettingSource object`

        No settings level sets a value, and the built-in default applies.

        - `type: "default"`

      - `BetaClaudeTagSlackGridChannelSettingSource object`

        The value comes from the addressed channel as it is set up under another workspace of its Enterprise Grid: a channel shared across the Grid keeps one Slack channel identifier in every workspace that sees it.

        - `type: "slack_grid_channel"`

        - `slack: BetaClaudeTagSlackChannelIdentifiers`

          Slack's own identifiers for the channel under that other workspace.

    - `environment_id: BetaClaudeTagSettingSource or null`

      The settings level `environment_id` comes from.

    - `guest_policy: BetaClaudeTagSettingSource or null`

      The settings level `guest_policy` comes from.

    - `instructions: array of BetaClaudeTagSettingSource`

      Every settings level that contributes text to `instructions`, broadest first, in the order their text is joined. Empty when none does.

      - `BetaClaudeTagSlackChannelSettingSource object`

        The value comes from the addressed Slack channel itself.

      - `BetaClaudeTagSlackWorkspaceSettingSource object`

        The value comes from a Slack workspace of the organization.

      - `BetaClaudeTagSlackParentChannelSettingSource object`

        The value comes from the channel that a code channel was started from. A parent channel contributes `instructions` and `environment_id` only.

      - `BetaClaudeTagSlackDefaultSettingSource object`

        The value comes from the organization's Slack defaults, which have no identifier.

      - `BetaClaudeTagDefaultSettingSource object`

        No settings level sets a value, and the built-in default applies.

      - `BetaClaudeTagSlackGridChannelSettingSource object`

        The value comes from the addressed channel as it is set up under another workspace of its Enterprise Grid: a channel shared across the Grid keeps one Slack channel identifier in every workspace that sees it.

    - `model: BetaClaudeTagSettingSource or null`

      The settings level `model` comes from.

    - `reply_mode: BetaClaudeTagSettingSource or null`

      The settings level `reply_mode` comes from: the channel when it stores one. With `include_inherited=true` and no stored mode it is `default`.

  - `updated_at: string`

    Time Claude Tag's record of the channel last changed. It moves on every change to a setting, and can also move when something no response holds changes, so a later value says to read the channel again, not that a setting changed. Attaching or detaching a Bundle does not by itself move it.

    format: date-time

- `next_page: string or null`

  Cursor for the next page. Null on the last page.

#### Errors

Any method can also return the general [HTTP errors](https://platform.claude.com/docs/en/api/errors?sdk=http).

Each code below is the value of `error.details.error_code` in the response body.

- `api_key_scope_missing` (HTTP status 403)

  The API key lacks the scope the request needs: `read:claude_tag` for a read, `write:claude_tag` for a change.

- `claude_tag_writes_not_enabled` (HTTP status 403)

  Changes through the Claude Tag API are not enabled for the organization.

- `compliance_configuration_restricted` (HTTP status 403)

  The organization's compliance configuration does not let Claude Tag store anything new.

- `organization_level_scoped_api_key_required` (HTTP status 403)

  The credential is not a scoped API key that is bound at the organization level.

#### Example

```bash
curl -G https://api.anthropic.com/v1/organizations/claude_tag/slack_channels \
    -H 'anthropic-version: 2026-10-21' \
    -H 'anthropic-beta: experimental-claude-tag-2026-10-21' \
    -H "Authorization: Bearer $ANTHROPIC_API_KEY" \
    -d 'slack_workspace_id=slack_workspace_id'
```

##### Response (200)

```json
{
  "data": [
    {
      "id": "id",
      "created_at": "2019-12-27T18:11:19.117Z",
      "settings": {
        "enabled": true,
        "environment_id": "environment_id",
        "guest_policy": {
          "type": "allow"
        },
        "instructions": "instructions",
        "model": "model",
        "reply_mode": {
          "type": "automatic"
        }
      },
      "slack": {
        "channel_id": "C0456EFGH",
        "workspace_id": "T0123ABCD"
      },
      "sources": {
        "enabled": {
          "slack_channel_id": "slack_channel_id",
          "type": "slack_channel"
        },
        "environment_id": {
          "slack_channel_id": "slack_channel_id",
          "type": "slack_channel"
        },
        "guest_policy": {
          "slack_channel_id": "slack_channel_id",
          "type": "slack_channel"
        },
        "instructions": [
          {
            "slack_channel_id": "slack_channel_id",
            "type": "slack_channel"
          }
        ],
        "model": {
          "slack_channel_id": "slack_channel_id",
          "type": "slack_channel"
        },
        "reply_mode": {
          "slack_channel_id": "slack_channel_id",
          "type": "slack_channel"
        }
      },
      "type": "slack_channel",
      "updated_at": "2019-12-27T18:11:19.117Z"
    }
  ],
  "next_page": "next_page"
}
```

### Get Slack Channel

**GET** `/v1/organizations/claude_tag/slack_channels/{id}`

Get one Slack channel and its settings. By default `settings` holds what the channel itself stores: a setting that is null there is not set on the channel and is inherited. With `include_inherited=true`, `settings` holds what applies in the channel once the settings levels above it are taken into account, and the request fails with 503 rather than resolve against a settings level that could not be read. Either way `sources` names the settings level each value comes from, so a caller tells the channel's own value from an inherited one by its source, not by whether it is null.

#### Path parameters

- `id: string`

  The channel's identifier, starting with `slch_`.

#### Query parameters

- `include_inherited: optional boolean`

  When `true`, `settings` holds what applies in the channel once the settings levels above it are taken into account, and every member of `sources` names the level a value comes from. When `false` or left out, `settings` holds what the channel itself stores.

#### Headers

- `"anthropic-version": optional string`

  The version of the Claude API you want to use.

  Read more about versioning and our version history [here](https://platform.claude.com/docs/en/api/versioning?sdk=http).

- `"anthropic-beta": optional array of AnthropicBeta`

  This endpoint is in beta: requests must send `experimental-claude-tag-2026-10-21` in this header.

  - `string`

  - `"computer-use-2024-10-22"`

  - `"computer-use-2025-01-24"`

  - `"output-128k-2025-02-19"`

  - `"mcp-client-2025-04-04"`

  - `"mcp-client-2025-11-20"`

  - `"dev-full-thinking-2025-05-14"`

  - `"interleaved-thinking-2025-05-14"`

  - `"code-execution-2025-05-22"`

  - `"context-1m-2025-08-07"`

  - `"context-management-2025-06-27"`

  - `"model-context-window-exceeded-2025-08-26"`

  - `"fast-mode-2026-02-01"`

  - `"output-300k-2026-03-24"`

  - `"user-profiles-2026-03-24"`

  - `"user-profiles-2026-08-18"`

  - `"user-profiles-2026-09-04"`

  - `"advisor-tool-2026-03-01"`

  - `"managed-agents-2026-04-01"`

  - `"dreaming-2026-04-21"`

  - `"thinking-token-count-2026-05-13"`

  - `"server-side-fallback-2026-06-01"`

  - `"server-side-fallback-2026-07-01"`

  - `"fallback-credit-2026-06-01"`

  - `"fallback-credit-2026-07-01"`

  - `"agent-memory-2026-07-22"`

  - `"mid-conversation-tool-changes-2026-07-01"`

  - `"compact-2026-01-12"`

  - `"computer-use-2025-11-24"`

  - `"mcp-tunnels-2026-06-22"`

  - `"structured-outputs-2025-11-13"`

  - `"task-budgets-2026-03-13"`

  - `"thinking-display-updates-2026-08-18"`

  - `"mid-conversation-output-config-2026-07-01"`

  - `"thinking-binding-controls-2026-08-01"`

  - `"mid-conversation-system-clear-at-2026-08-21"`

  - `"compact-2026-09-04"`

  - `"inline-tools-2026-09-15"`

  - `"mcp-client-2026-09-15"`

  - `"ce-plugins-2026-09-01"`

  - `"spend-limit-reads-2026-09-26"`

  - `"telemetry-destinations-2026-08-11"`

  - `"webhooks-2026-10-07"`

  - `"admin-user-sign-out-2026-10-08"`

  - `"message-threads-2026-08-12"`

  - `"analytics-usage-cost-2026-08-24"`

  - `"experimental-claude-tag-2026-10-21"`

  - `"admin-ip-allowlist-2026-10-22"`

  - `"ce-claude-code-managed-settings-2026-10-06"`

  - `"ce-connectors-2026-09-16"`

  - `"ce-project-tags-2026-10-09"`

  - `"efs-2026-10-01"`

  - `"google-managed-data-controls-2026-09-01"`

  - `"mcp-client-2026-11-21"`

  - `"platform-efs-attestation-2026-11-05"`

  - `"resumption-2026-10-08"`

  - `"thinking-display-titles-2026-12-01"`

  - `"user-profiles-billing-2026-10-01"`

#### Returns

- `BetaClaudeTagSlackChannel object`

  A Slack channel set up for Claude Tag, with the settings it stores or, with `include_inherited`, the settings that apply in it.

  - `type: "slack_channel"`

  - `id: string`

    The channel's identifier. Starts with `slch_`. It does not change for as long as the channel is set up, with one exception: a channel that is not configured can get a new one. A channel that is removed and set up again also has a new one. The old one keeps returning 404; look the channel up by its Slack identifiers for the new one.

  - `created_at: string`

    Time the channel was set up, by whichever route. It does not change for as long as `id` does not.

    format: date-time

  - `settings: BetaClaudeTagSettings`

    What the channel itself stores or, with `include_inherited`, what applies in it. `sources` says which.

    - `enabled: boolean or null`

      Whether Claude is on. The nearest settings level that sets it decides.

    - `environment_id: string or null`

      The environment Claude's sessions run in, starting with `env_`, or the identifier of a self-hosted runner pool, starting with `ccpool_`. The nearest settings level that sets it decides.

    - `guest_policy: BetaClaudeTagGuestPolicy or null`

      What Claude does in a channel while a Slack guest is in it. The nearest settings level that sets it decides.

      - `BetaClaudeTagGuestPolicyAllow object`

        Claude answers in the channel.

        - `type: "allow"`

      - `BetaClaudeTagGuestPolicyRestrict object`

        Claude does not answer in the channel.

        - `type: "restrict"`

      - `BetaClaudeTagGuestPolicyChannelOnly object`

        Claude answers with only the Bundles attached to the channel itself.

        - `type: "channel_only"`

    - `instructions: string or null`

      Instructions for Claude. Instructions add up: the text of every settings level that sets it is joined, broadest first.

    - `model: string or null`

      The model Claude uses: a model identifier or the name of a model line. The nearest settings level that sets it decides. When none does, Claude uses the product's default model.

    - `reply_mode: BetaClaudeTagReplyMode or null`

      How Claude takes part in the channel. Only a channel stores one, and no settings level passes one on, so it is always null on a workspace. Null on a channel means the channel stores none yet: Claude then follows the reply mode chosen in Slack, if one was, else `automatic`. A stored reply mode can be changed but never cleared.

      - `BetaClaudeTagReplyModeAutomatic object`

        Claude reads along and joins in when it can help, and pauses on its own in quiet or busy channels.

        - `type: "automatic"`

      - `BetaClaudeTagReplyModeMentionOnly object`

        Claude replies only when it is @-mentioned.

        - `type: "mention_only"`

      - `BetaClaudeTagReplyModeAlwaysAwake object`

        Like `automatic`, but Claude never pauses on its own. Available where it is enabled for the channel.

        - `type: "always_awake"`

      - `BetaClaudeTagReplyModeThread object`

        Every new top-level message in the channel gets its own reply from Claude, in a thread under it. Available where it is enabled for the channel, and only once Claude has been used in the channel.

        - `type: "thread"`

  - `slack: BetaClaudeTagSlackChannelIdentifiers`

    Slack's own identifiers for the channel.

    - `channel_id: string`

      Slack's identifier for the channel, starting with `C` or `G`, such as `C0456EFGH`.

      minLength: 2, maxLength: 32

    - `workspace_id: string`

      Slack's identifier for the workspace the channel is in, starting with `T`, such as `T0123ABCD`.

      minLength: 2, maxLength: 32

  - `sources: BetaClaudeTagSettingSources`

    For each setting, the settings level its value in `settings` comes from.

    - `enabled: BetaClaudeTagSettingSource or null`

      The settings level `enabled` comes from.

      - `BetaClaudeTagSlackChannelSettingSource object`

        The value comes from the addressed Slack channel itself.

        - `type: "slack_channel"`

        - `slack_channel_id: string`

          The channel's identifier, starting with `slch_`.

      - `BetaClaudeTagSlackWorkspaceSettingSource object`

        The value comes from a Slack workspace of the organization.

        - `type: "slack_workspace"`

        - `slack_workspace_id: string`

          The workspace's identifier, starting with `slws_`.

      - `BetaClaudeTagSlackParentChannelSettingSource object`

        The value comes from the channel that a code channel was started from. A parent channel contributes `instructions` and `environment_id` only.

        - `type: "slack_parent_channel"`

        - `slack_channel_id: string`

          The parent channel's identifier, starting with `slch_`.

      - `BetaClaudeTagSlackDefaultSettingSource object`

        The value comes from the organization's Slack defaults, which have no identifier.

        - `type: "slack_default"`

      - `BetaClaudeTagDefaultSettingSource object`

        No settings level sets a value, and the built-in default applies.

        - `type: "default"`

      - `BetaClaudeTagSlackGridChannelSettingSource object`

        The value comes from the addressed channel as it is set up under another workspace of its Enterprise Grid: a channel shared across the Grid keeps one Slack channel identifier in every workspace that sees it.

        - `type: "slack_grid_channel"`

        - `slack: BetaClaudeTagSlackChannelIdentifiers`

          Slack's own identifiers for the channel under that other workspace.

    - `environment_id: BetaClaudeTagSettingSource or null`

      The settings level `environment_id` comes from.

    - `guest_policy: BetaClaudeTagSettingSource or null`

      The settings level `guest_policy` comes from.

    - `instructions: array of BetaClaudeTagSettingSource`

      Every settings level that contributes text to `instructions`, broadest first, in the order their text is joined. Empty when none does.

      - `BetaClaudeTagSlackChannelSettingSource object`

        The value comes from the addressed Slack channel itself.

      - `BetaClaudeTagSlackWorkspaceSettingSource object`

        The value comes from a Slack workspace of the organization.

      - `BetaClaudeTagSlackParentChannelSettingSource object`

        The value comes from the channel that a code channel was started from. A parent channel contributes `instructions` and `environment_id` only.

      - `BetaClaudeTagSlackDefaultSettingSource object`

        The value comes from the organization's Slack defaults, which have no identifier.

      - `BetaClaudeTagDefaultSettingSource object`

        No settings level sets a value, and the built-in default applies.

      - `BetaClaudeTagSlackGridChannelSettingSource object`

        The value comes from the addressed channel as it is set up under another workspace of its Enterprise Grid: a channel shared across the Grid keeps one Slack channel identifier in every workspace that sees it.

    - `model: BetaClaudeTagSettingSource or null`

      The settings level `model` comes from.

    - `reply_mode: BetaClaudeTagSettingSource or null`

      The settings level `reply_mode` comes from: the channel when it stores one. With `include_inherited=true` and no stored mode it is `default`.

  - `updated_at: string`

    Time Claude Tag's record of the channel last changed. It moves on every change to a setting, and can also move when something no response holds changes, so a later value says to read the channel again, not that a setting changed. Attaching or detaching a Bundle does not by itself move it.

    format: date-time

#### Errors

Any method can also return the general [HTTP errors](https://platform.claude.com/docs/en/api/errors?sdk=http).

Each code below is the value of `error.details.error_code` in the response body.

- `api_key_scope_missing` (HTTP status 403)

  The API key lacks the scope the request needs: `read:claude_tag` for a read, `write:claude_tag` for a change.

- `claude_tag_writes_not_enabled` (HTTP status 403)

  Changes through the Claude Tag API are not enabled for the organization.

- `compliance_configuration_restricted` (HTTP status 403)

  The organization's compliance configuration does not let Claude Tag store anything new.

- `organization_level_scoped_api_key_required` (HTTP status 403)

  The credential is not a scoped API key that is bound at the organization level.

#### Example

```bash
curl https://api.anthropic.com/v1/organizations/claude_tag/slack_channels/$ID \
    -H 'anthropic-version: 2026-10-21' \
    -H 'anthropic-beta: experimental-claude-tag-2026-10-21' \
    -H "Authorization: Bearer $ANTHROPIC_API_KEY"
```

##### Response (200)

```json
{
  "id": "id",
  "created_at": "2019-12-27T18:11:19.117Z",
  "settings": {
    "enabled": true,
    "environment_id": "environment_id",
    "guest_policy": {
      "type": "allow"
    },
    "instructions": "instructions",
    "model": "model",
    "reply_mode": {
      "type": "automatic"
    }
  },
  "slack": {
    "channel_id": "C0456EFGH",
    "workspace_id": "T0123ABCD"
  },
  "sources": {
    "enabled": {
      "slack_channel_id": "slack_channel_id",
      "type": "slack_channel"
    },
    "environment_id": {
      "slack_channel_id": "slack_channel_id",
      "type": "slack_channel"
    },
    "guest_policy": {
      "slack_channel_id": "slack_channel_id",
      "type": "slack_channel"
    },
    "instructions": [
      {
        "slack_channel_id": "slack_channel_id",
        "type": "slack_channel"
      }
    ],
    "model": {
      "slack_channel_id": "slack_channel_id",
      "type": "slack_channel"
    },
    "reply_mode": {
      "slack_channel_id": "slack_channel_id",
      "type": "slack_channel"
    }
  },
  "type": "slack_channel",
  "updated_at": "2019-12-27T18:11:19.117Z"
}
```

### Update Slack Channel

**POST** `/v1/organizations/claude_tag/slack_channels/{id}`

Change the settings a Slack channel stores. The update is partial: a setting left out is unchanged, and a setting sent as null is cleared, so the channel inherits it. If any value is refused, no setting in the request is stored. A group direct message takes no settings and returns 400.

#### Path parameters

- `id: string`

  The channel's identifier, starting with `slch_`.

#### Headers

- `"anthropic-version": optional string`

  The version of the Claude API you want to use.

  Read more about versioning and our version history [here](https://platform.claude.com/docs/en/api/versioning?sdk=http).

- `"anthropic-beta": optional array of AnthropicBeta`

  This endpoint is in beta: requests must send `experimental-claude-tag-2026-10-21` in this header.

  - `string`

  - `"computer-use-2024-10-22"`

  - `"computer-use-2025-01-24"`

  - `"output-128k-2025-02-19"`

  - `"mcp-client-2025-04-04"`

  - `"mcp-client-2025-11-20"`

  - `"dev-full-thinking-2025-05-14"`

  - `"interleaved-thinking-2025-05-14"`

  - `"code-execution-2025-05-22"`

  - `"context-1m-2025-08-07"`

  - `"context-management-2025-06-27"`

  - `"model-context-window-exceeded-2025-08-26"`

  - `"fast-mode-2026-02-01"`

  - `"output-300k-2026-03-24"`

  - `"user-profiles-2026-03-24"`

  - `"user-profiles-2026-08-18"`

  - `"user-profiles-2026-09-04"`

  - `"advisor-tool-2026-03-01"`

  - `"managed-agents-2026-04-01"`

  - `"dreaming-2026-04-21"`

  - `"thinking-token-count-2026-05-13"`

  - `"server-side-fallback-2026-06-01"`

  - `"server-side-fallback-2026-07-01"`

  - `"fallback-credit-2026-06-01"`

  - `"fallback-credit-2026-07-01"`

  - `"agent-memory-2026-07-22"`

  - `"mid-conversation-tool-changes-2026-07-01"`

  - `"compact-2026-01-12"`

  - `"computer-use-2025-11-24"`

  - `"mcp-tunnels-2026-06-22"`

  - `"structured-outputs-2025-11-13"`

  - `"task-budgets-2026-03-13"`

  - `"thinking-display-updates-2026-08-18"`

  - `"mid-conversation-output-config-2026-07-01"`

  - `"thinking-binding-controls-2026-08-01"`

  - `"mid-conversation-system-clear-at-2026-08-21"`

  - `"compact-2026-09-04"`

  - `"inline-tools-2026-09-15"`

  - `"mcp-client-2026-09-15"`

  - `"ce-plugins-2026-09-01"`

  - `"spend-limit-reads-2026-09-26"`

  - `"telemetry-destinations-2026-08-11"`

  - `"webhooks-2026-10-07"`

  - `"admin-user-sign-out-2026-10-08"`

  - `"message-threads-2026-08-12"`

  - `"analytics-usage-cost-2026-08-24"`

  - `"experimental-claude-tag-2026-10-21"`

  - `"admin-ip-allowlist-2026-10-22"`

  - `"ce-claude-code-managed-settings-2026-10-06"`

  - `"ce-connectors-2026-09-16"`

  - `"ce-project-tags-2026-10-09"`

  - `"efs-2026-10-01"`

  - `"google-managed-data-controls-2026-09-01"`

  - `"mcp-client-2026-11-21"`

  - `"platform-efs-attestation-2026-11-05"`

  - `"resumption-2026-10-08"`

  - `"thinking-display-titles-2026-12-01"`

  - `"user-profiles-billing-2026-10-01"`

#### Body parameters

- `settings: BetaClaudeTagSettingsUpdate`

  The settings to change.

  - `enabled: optional boolean or null`

    Whether Claude is on. `true` on a channel turns Claude on in it even when its workspace stores `false`. Null clears it.

  - `environment_id: optional string or null`

    The environment Claude's sessions run in: the identifier of an active environment of the organization, starting with `env_`, or of a self-hosted runner pool of the organization that every member may use, starting with `ccpool_`. Null clears it.

    minLength: 1, maxLength: 64

  - `guest_policy: optional BetaClaudeTagGuestPolicy or null`

    What Claude does in a channel while a Slack guest is in it. Null clears it.

    - `BetaClaudeTagGuestPolicyAllow object`

      Claude answers in the channel.

      - `type: "allow"`

    - `BetaClaudeTagGuestPolicyRestrict object`

      Claude does not answer in the channel.

      - `type: "restrict"`

    - `BetaClaudeTagGuestPolicyChannelOnly object`

      Claude answers with only the Bundles attached to the channel itself.

      - `type: "channel_only"`

  - `instructions: optional string or null`

    Instructions for Claude, up to 8,192 characters after leading and trailing white space is trimmed. Null or blank text clears them.

  - `model: optional string or null`

    The model Claude uses: the identifier of a model, or the name of a model line, that the organization is entitled to for Claude Tag. Null clears it.

    minLength: 1, maxLength: 128

  - `reply_mode: optional BetaClaudeTagReplyMode or null`

    How Claude takes part in the channel: `automatic`, `mention_only`, `always_awake` or `thread`. Only a channel takes one: an update of a workspace that sends a value is refused, and one that sends null changes nothing. Null never clears it: sent to a channel that stores none it changes nothing, and sent to a channel that stores one it is refused, because a stored reply mode can be changed but never cleared; a caller that wants Claude's default behavior sends `automatic`.

    - `BetaClaudeTagReplyModeAutomatic object`

      Claude reads along and joins in when it can help, and pauses on its own in quiet or busy channels.

      - `type: "automatic"`

    - `BetaClaudeTagReplyModeMentionOnly object`

      Claude replies only when it is @-mentioned.

      - `type: "mention_only"`

    - `BetaClaudeTagReplyModeAlwaysAwake object`

      Like `automatic`, but Claude never pauses on its own. Available where it is enabled for the channel.

      - `type: "always_awake"`

    - `BetaClaudeTagReplyModeThread object`

      Every new top-level message in the channel gets its own reply from Claude, in a thread under it. Available where it is enabled for the channel, and only once Claude has been used in the channel.

      - `type: "thread"`

#### Returns

- `BetaClaudeTagSlackChannel object`

  A Slack channel set up for Claude Tag, with the settings it stores or, with `include_inherited`, the settings that apply in it.

  - `type: "slack_channel"`

  - `id: string`

    The channel's identifier. Starts with `slch_`. It does not change for as long as the channel is set up, with one exception: a channel that is not configured can get a new one. A channel that is removed and set up again also has a new one. The old one keeps returning 404; look the channel up by its Slack identifiers for the new one.

  - `created_at: string`

    Time the channel was set up, by whichever route. It does not change for as long as `id` does not.

    format: date-time

  - `settings: BetaClaudeTagSettings`

    What the channel itself stores or, with `include_inherited`, what applies in it. `sources` says which.

    - `enabled: boolean or null`

      Whether Claude is on. The nearest settings level that sets it decides.

    - `environment_id: string or null`

      The environment Claude's sessions run in, starting with `env_`, or the identifier of a self-hosted runner pool, starting with `ccpool_`. The nearest settings level that sets it decides.

    - `guest_policy: BetaClaudeTagGuestPolicy or null`

      What Claude does in a channel while a Slack guest is in it. The nearest settings level that sets it decides.

      - `BetaClaudeTagGuestPolicyAllow object`

        Claude answers in the channel.

        - `type: "allow"`

      - `BetaClaudeTagGuestPolicyRestrict object`

        Claude does not answer in the channel.

        - `type: "restrict"`

      - `BetaClaudeTagGuestPolicyChannelOnly object`

        Claude answers with only the Bundles attached to the channel itself.

        - `type: "channel_only"`

    - `instructions: string or null`

      Instructions for Claude. Instructions add up: the text of every settings level that sets it is joined, broadest first.

    - `model: string or null`

      The model Claude uses: a model identifier or the name of a model line. The nearest settings level that sets it decides. When none does, Claude uses the product's default model.

    - `reply_mode: BetaClaudeTagReplyMode or null`

      How Claude takes part in the channel. Only a channel stores one, and no settings level passes one on, so it is always null on a workspace. Null on a channel means the channel stores none yet: Claude then follows the reply mode chosen in Slack, if one was, else `automatic`. A stored reply mode can be changed but never cleared.

      - `BetaClaudeTagReplyModeAutomatic object`

        Claude reads along and joins in when it can help, and pauses on its own in quiet or busy channels.

        - `type: "automatic"`

      - `BetaClaudeTagReplyModeMentionOnly object`

        Claude replies only when it is @-mentioned.

        - `type: "mention_only"`

      - `BetaClaudeTagReplyModeAlwaysAwake object`

        Like `automatic`, but Claude never pauses on its own. Available where it is enabled for the channel.

        - `type: "always_awake"`

      - `BetaClaudeTagReplyModeThread object`

        Every new top-level message in the channel gets its own reply from Claude, in a thread under it. Available where it is enabled for the channel, and only once Claude has been used in the channel.

        - `type: "thread"`

  - `slack: BetaClaudeTagSlackChannelIdentifiers`

    Slack's own identifiers for the channel.

    - `channel_id: string`

      Slack's identifier for the channel, starting with `C` or `G`, such as `C0456EFGH`.

      minLength: 2, maxLength: 32

    - `workspace_id: string`

      Slack's identifier for the workspace the channel is in, starting with `T`, such as `T0123ABCD`.

      minLength: 2, maxLength: 32

  - `sources: BetaClaudeTagSettingSources`

    For each setting, the settings level its value in `settings` comes from.

    - `enabled: BetaClaudeTagSettingSource or null`

      The settings level `enabled` comes from.

      - `BetaClaudeTagSlackChannelSettingSource object`

        The value comes from the addressed Slack channel itself.

        - `type: "slack_channel"`

        - `slack_channel_id: string`

          The channel's identifier, starting with `slch_`.

      - `BetaClaudeTagSlackWorkspaceSettingSource object`

        The value comes from a Slack workspace of the organization.

        - `type: "slack_workspace"`

        - `slack_workspace_id: string`

          The workspace's identifier, starting with `slws_`.

      - `BetaClaudeTagSlackParentChannelSettingSource object`

        The value comes from the channel that a code channel was started from. A parent channel contributes `instructions` and `environment_id` only.

        - `type: "slack_parent_channel"`

        - `slack_channel_id: string`

          The parent channel's identifier, starting with `slch_`.

      - `BetaClaudeTagSlackDefaultSettingSource object`

        The value comes from the organization's Slack defaults, which have no identifier.

        - `type: "slack_default"`

      - `BetaClaudeTagDefaultSettingSource object`

        No settings level sets a value, and the built-in default applies.

        - `type: "default"`

      - `BetaClaudeTagSlackGridChannelSettingSource object`

        The value comes from the addressed channel as it is set up under another workspace of its Enterprise Grid: a channel shared across the Grid keeps one Slack channel identifier in every workspace that sees it.

        - `type: "slack_grid_channel"`

        - `slack: BetaClaudeTagSlackChannelIdentifiers`

          Slack's own identifiers for the channel under that other workspace.

    - `environment_id: BetaClaudeTagSettingSource or null`

      The settings level `environment_id` comes from.

    - `guest_policy: BetaClaudeTagSettingSource or null`

      The settings level `guest_policy` comes from.

    - `instructions: array of BetaClaudeTagSettingSource`

      Every settings level that contributes text to `instructions`, broadest first, in the order their text is joined. Empty when none does.

      - `BetaClaudeTagSlackChannelSettingSource object`

        The value comes from the addressed Slack channel itself.

      - `BetaClaudeTagSlackWorkspaceSettingSource object`

        The value comes from a Slack workspace of the organization.

      - `BetaClaudeTagSlackParentChannelSettingSource object`

        The value comes from the channel that a code channel was started from. A parent channel contributes `instructions` and `environment_id` only.

      - `BetaClaudeTagSlackDefaultSettingSource object`

        The value comes from the organization's Slack defaults, which have no identifier.

      - `BetaClaudeTagDefaultSettingSource object`

        No settings level sets a value, and the built-in default applies.

      - `BetaClaudeTagSlackGridChannelSettingSource object`

        The value comes from the addressed channel as it is set up under another workspace of its Enterprise Grid: a channel shared across the Grid keeps one Slack channel identifier in every workspace that sees it.

    - `model: BetaClaudeTagSettingSource or null`

      The settings level `model` comes from.

    - `reply_mode: BetaClaudeTagSettingSource or null`

      The settings level `reply_mode` comes from: the channel when it stores one. With `include_inherited=true` and no stored mode it is `default`.

  - `updated_at: string`

    Time Claude Tag's record of the channel last changed. It moves on every change to a setting, and can also move when something no response holds changes, so a later value says to read the channel again, not that a setting changed. Attaching or detaching a Bundle does not by itself move it.

    format: date-time

#### Errors

Any method can also return the general [HTTP errors](https://platform.claude.com/docs/en/api/errors?sdk=http).

Each code below is the value of `error.details.error_code` in the response body.

- `api_key_scope_missing` (HTTP status 403)

  The API key lacks the scope the request needs: `read:claude_tag` for a read, `write:claude_tag` for a change.

- `claude_tag_writes_not_enabled` (HTTP status 403)

  Changes through the Claude Tag API are not enabled for the organization.

- `compliance_configuration_restricted` (HTTP status 403)

  The organization's compliance configuration does not let Claude Tag store anything new.

- `organization_level_scoped_api_key_required` (HTTP status 403)

  The credential is not a scoped API key that is bound at the organization level.

- `environment_not_found` (HTTP status 404)

  `settings.environment_id` names no Environment within the organization's reach.

- `slack_channel_set_up_environment_not_found` (HTTP status 404)

  `settings.environment_id` names no Environment within the organization's reach, and the request had set the channel up by then. The channel stays set up with every setting unset.

- `slack_channel_set_up_settings_conflict` (HTTP status 409)

  The request set the channel up, and something else then changed the channel or removed it. Nothing of `settings` was stored.

#### Example

```bash
curl https://api.anthropic.com/v1/organizations/claude_tag/slack_channels/$ID \
    -H 'Content-Type: application/json' \
    -H 'anthropic-version: 2026-10-21' \
    -H 'anthropic-beta: experimental-claude-tag-2026-10-21' \
    -H "Authorization: Bearer $ANTHROPIC_API_KEY" \
    -d '{
          "settings": {}
        }'
```

##### Response (200)

```json
{
  "id": "id",
  "created_at": "2019-12-27T18:11:19.117Z",
  "settings": {
    "enabled": true,
    "environment_id": "environment_id",
    "guest_policy": {
      "type": "allow"
    },
    "instructions": "instructions",
    "model": "model",
    "reply_mode": {
      "type": "automatic"
    }
  },
  "slack": {
    "channel_id": "C0456EFGH",
    "workspace_id": "T0123ABCD"
  },
  "sources": {
    "enabled": {
      "slack_channel_id": "slack_channel_id",
      "type": "slack_channel"
    },
    "environment_id": {
      "slack_channel_id": "slack_channel_id",
      "type": "slack_channel"
    },
    "guest_policy": {
      "slack_channel_id": "slack_channel_id",
      "type": "slack_channel"
    },
    "instructions": [
      {
        "slack_channel_id": "slack_channel_id",
        "type": "slack_channel"
      }
    ],
    "model": {
      "slack_channel_id": "slack_channel_id",
      "type": "slack_channel"
    },
    "reply_mode": {
      "slack_channel_id": "slack_channel_id",
      "type": "slack_channel"
    }
  },
  "type": "slack_channel",
  "updated_at": "2019-12-27T18:11:19.117Z"
}
```

### Remove Slack Channel

**DELETE** `/v1/organizations/claude_tag/slack_channels/{id}`

Remove a Slack channel from Claude Tag. This deletes the channel's stored settings and its Bundle Targets at once, and then, in the background, the channel's sessions and their transcripts, its memory, its routines and the artifacts published from it. None of it can be restored. The channel in Slack and its messages are unchanged. The request is refused with 400 and `error.details.error_code` `slack_channel_enabled` while `enabled` resolves to `true` for the channel, as a read with `include_inherited=true` returns it: set `enabled` to `false` on the channel first. This guards against removing a channel in use by mistake; it is not a way to keep Claude out, because the removal deletes the channel's own `enabled: false` with its other settings, after which the channel inherits again and Claude's next use of it can set it up anew with a new identifier. The identifier returns 404 as soon as the request returns, so a repeated removal returns 404. A group direct message returns 400, and so does a channel that holds configuration this API does not manage.

#### Path parameters

- `id: string`

  The channel's identifier, starting with `slch_`.

#### Headers

- `"anthropic-version": optional string`

  The version of the Claude API you want to use.

  Read more about versioning and our version history [here](https://platform.claude.com/docs/en/api/versioning?sdk=http).

- `"anthropic-beta": optional array of AnthropicBeta`

  This endpoint is in beta: requests must send `experimental-claude-tag-2026-10-21` in this header.

  - `string`

  - `"computer-use-2024-10-22"`

  - `"computer-use-2025-01-24"`

  - `"output-128k-2025-02-19"`

  - `"mcp-client-2025-04-04"`

  - `"mcp-client-2025-11-20"`

  - `"dev-full-thinking-2025-05-14"`

  - `"interleaved-thinking-2025-05-14"`

  - `"code-execution-2025-05-22"`

  - `"context-1m-2025-08-07"`

  - `"context-management-2025-06-27"`

  - `"model-context-window-exceeded-2025-08-26"`

  - `"fast-mode-2026-02-01"`

  - `"output-300k-2026-03-24"`

  - `"user-profiles-2026-03-24"`

  - `"user-profiles-2026-08-18"`

  - `"user-profiles-2026-09-04"`

  - `"advisor-tool-2026-03-01"`

  - `"managed-agents-2026-04-01"`

  - `"dreaming-2026-04-21"`

  - `"thinking-token-count-2026-05-13"`

  - `"server-side-fallback-2026-06-01"`

  - `"server-side-fallback-2026-07-01"`

  - `"fallback-credit-2026-06-01"`

  - `"fallback-credit-2026-07-01"`

  - `"agent-memory-2026-07-22"`

  - `"mid-conversation-tool-changes-2026-07-01"`

  - `"compact-2026-01-12"`

  - `"computer-use-2025-11-24"`

  - `"mcp-tunnels-2026-06-22"`

  - `"structured-outputs-2025-11-13"`

  - `"task-budgets-2026-03-13"`

  - `"thinking-display-updates-2026-08-18"`

  - `"mid-conversation-output-config-2026-07-01"`

  - `"thinking-binding-controls-2026-08-01"`

  - `"mid-conversation-system-clear-at-2026-08-21"`

  - `"compact-2026-09-04"`

  - `"inline-tools-2026-09-15"`

  - `"mcp-client-2026-09-15"`

  - `"ce-plugins-2026-09-01"`

  - `"spend-limit-reads-2026-09-26"`

  - `"telemetry-destinations-2026-08-11"`

  - `"webhooks-2026-10-07"`

  - `"admin-user-sign-out-2026-10-08"`

  - `"message-threads-2026-08-12"`

  - `"analytics-usage-cost-2026-08-24"`

  - `"experimental-claude-tag-2026-10-21"`

  - `"admin-ip-allowlist-2026-10-22"`

  - `"ce-claude-code-managed-settings-2026-10-06"`

  - `"ce-connectors-2026-09-16"`

  - `"ce-project-tags-2026-10-09"`

  - `"efs-2026-10-01"`

  - `"google-managed-data-controls-2026-09-01"`

  - `"mcp-client-2026-11-21"`

  - `"platform-efs-attestation-2026-11-05"`

  - `"resumption-2026-10-08"`

  - `"thinking-display-titles-2026-12-01"`

  - `"user-profiles-billing-2026-10-01"`

#### Returns

- `BetaClaudeTagDeletedSlackChannel object`

  Confirms that a Slack channel was removed from Claude Tag.

  - `type: "slack_channel_deleted"`

  - `slack_channel_id: string`

    The removed channel's identifier, starting with `slch_`.

  - `id: string`

    **Deprecated**: Use `slack_channel_id` instead. It always has the same value as `id`.

    The removed channel's identifier.

#### Errors

Any method can also return the general [HTTP errors](https://platform.claude.com/docs/en/api/errors?sdk=http).

Each code below is the value of `error.details.error_code` in the response body.

- `api_key_scope_missing` (HTTP status 403)

  The API key lacks the scope the request needs: `read:claude_tag` for a read, `write:claude_tag` for a change.

- `claude_tag_writes_not_enabled` (HTTP status 403)

  Changes through the Claude Tag API are not enabled for the organization.

- `compliance_configuration_restricted` (HTTP status 403)

  The organization's compliance configuration does not let Claude Tag store anything new.

- `organization_level_scoped_api_key_required` (HTTP status 403)

  The credential is not a scoped API key that is bound at the organization level.

- `slack_channel_set_up_settings_conflict` (HTTP status 409)

  The request set the channel up, and something else then changed the channel or removed it. Nothing of `settings` was stored.

#### Example

```bash
curl https://api.anthropic.com/v1/organizations/claude_tag/slack_channels/$ID \
    -X DELETE \
    -H 'anthropic-version: 2026-10-21' \
    -H 'anthropic-beta: experimental-claude-tag-2026-10-21' \
    -H "Authorization: Bearer $ANTHROPIC_API_KEY"
```

##### Response (200)

```json
{
  "id": "id",
  "slack_channel_id": "slack_channel_id",
  "type": "slack_channel_deleted"
}
```

## Claude Tag › Slack Workspaces

### List Slack Workspaces

**GET** `/v1/organizations/claude_tag/slack_workspaces`

List the set-up Slack workspaces the organization owns, newest first by `created_at`. Pass `slack_workspace_id` to look one workspace up by its Slack identifier: `data` then holds that workspace, or is empty when it is not set up. A workspace of a Slack Enterprise Grid the organization has connected returns 404 until it is set up. With `include_inherited=true` each workspace's `settings` holds what applies in it, and the request fails with 503 rather than resolve against a settings level that could not be read. A `page` cursor resumes only a request with the same `include_inherited`.

#### Query parameters

- `include_inherited: optional boolean`

  When `true`, `settings` holds what applies in each workspace once the organization's Slack defaults are taken into account, and every member of `sources` names the level a value comes from. When `false` or left out, `settings` holds what each workspace itself stores.

- `limit: optional number`

  Number of items to return per page, between 1 and 100. Defaults to 20.

  format: int32, maximum: 100

- `page: optional string`

  Opaque cursor from a previous response's `next_page`.

- `slack_workspace_id: optional string`

  Slack's identifier for one workspace, as in the workspace object's `slack.workspace_id`, not its `id`. With it `data` holds that workspace alone, or nothing when it is not set up.

#### Headers

- `"anthropic-version": optional string`

  The version of the Claude API you want to use.

  Read more about versioning and our version history [here](https://platform.claude.com/docs/en/api/versioning?sdk=http).

- `"anthropic-beta": optional array of AnthropicBeta`

  This endpoint is in beta: requests must send `experimental-claude-tag-2026-10-21` in this header.

  - `string`

  - `"computer-use-2024-10-22"`

  - `"computer-use-2025-01-24"`

  - `"output-128k-2025-02-19"`

  - `"mcp-client-2025-04-04"`

  - `"mcp-client-2025-11-20"`

  - `"dev-full-thinking-2025-05-14"`

  - `"interleaved-thinking-2025-05-14"`

  - `"code-execution-2025-05-22"`

  - `"context-1m-2025-08-07"`

  - `"context-management-2025-06-27"`

  - `"model-context-window-exceeded-2025-08-26"`

  - `"fast-mode-2026-02-01"`

  - `"output-300k-2026-03-24"`

  - `"user-profiles-2026-03-24"`

  - `"user-profiles-2026-08-18"`

  - `"user-profiles-2026-09-04"`

  - `"advisor-tool-2026-03-01"`

  - `"managed-agents-2026-04-01"`

  - `"dreaming-2026-04-21"`

  - `"thinking-token-count-2026-05-13"`

  - `"server-side-fallback-2026-06-01"`

  - `"server-side-fallback-2026-07-01"`

  - `"fallback-credit-2026-06-01"`

  - `"fallback-credit-2026-07-01"`

  - `"agent-memory-2026-07-22"`

  - `"mid-conversation-tool-changes-2026-07-01"`

  - `"compact-2026-01-12"`

  - `"computer-use-2025-11-24"`

  - `"mcp-tunnels-2026-06-22"`

  - `"structured-outputs-2025-11-13"`

  - `"task-budgets-2026-03-13"`

  - `"thinking-display-updates-2026-08-18"`

  - `"mid-conversation-output-config-2026-07-01"`

  - `"thinking-binding-controls-2026-08-01"`

  - `"mid-conversation-system-clear-at-2026-08-21"`

  - `"compact-2026-09-04"`

  - `"inline-tools-2026-09-15"`

  - `"mcp-client-2026-09-15"`

  - `"ce-plugins-2026-09-01"`

  - `"spend-limit-reads-2026-09-26"`

  - `"telemetry-destinations-2026-08-11"`

  - `"webhooks-2026-10-07"`

  - `"admin-user-sign-out-2026-10-08"`

  - `"message-threads-2026-08-12"`

  - `"analytics-usage-cost-2026-08-24"`

  - `"experimental-claude-tag-2026-10-21"`

  - `"admin-ip-allowlist-2026-10-22"`

  - `"ce-claude-code-managed-settings-2026-10-06"`

  - `"ce-connectors-2026-09-16"`

  - `"ce-project-tags-2026-10-09"`

  - `"efs-2026-10-01"`

  - `"google-managed-data-controls-2026-09-01"`

  - `"mcp-client-2026-11-21"`

  - `"platform-efs-attestation-2026-11-05"`

  - `"resumption-2026-10-08"`

  - `"thinking-display-titles-2026-12-01"`

  - `"user-profiles-billing-2026-10-01"`

#### Returns

- `data: array of BetaClaudeTagSlackWorkspace`

  Workspaces on this page, newest first.

  - `type: "slack_workspace"`

  - `id: string`

    The workspace's identifier. Starts with `slws_`. It does not change for as long as the workspace is set up. A workspace that is removed and set up again has a new one, and the old one keeps returning 404; look the workspace up by its Slack identifier for the new one.

  - `created_at: string`

    Time the workspace was set up, by whichever route. It does not change for as long as `id` does not.

    format: date-time

  - `settings: BetaClaudeTagSettings`

    What the workspace itself stores or, with `include_inherited`, what applies in it. `sources` says which.

    - `enabled: boolean or null`

      Whether Claude is on. The nearest settings level that sets it decides.

    - `environment_id: string or null`

      The environment Claude's sessions run in, starting with `env_`, or the identifier of a self-hosted runner pool, starting with `ccpool_`. The nearest settings level that sets it decides.

    - `guest_policy: BetaClaudeTagGuestPolicy or null`

      What Claude does in a channel while a Slack guest is in it. The nearest settings level that sets it decides.

      - `BetaClaudeTagGuestPolicyAllow object`

        Claude answers in the channel.

        - `type: "allow"`

      - `BetaClaudeTagGuestPolicyRestrict object`

        Claude does not answer in the channel.

        - `type: "restrict"`

      - `BetaClaudeTagGuestPolicyChannelOnly object`

        Claude answers with only the Bundles attached to the channel itself.

        - `type: "channel_only"`

    - `instructions: string or null`

      Instructions for Claude. Instructions add up: the text of every settings level that sets it is joined, broadest first.

    - `model: string or null`

      The model Claude uses: a model identifier or the name of a model line. The nearest settings level that sets it decides. When none does, Claude uses the product's default model.

    - `reply_mode: BetaClaudeTagReplyMode or null`

      How Claude takes part in the channel. Only a channel stores one, and no settings level passes one on, so it is always null on a workspace. Null on a channel means the channel stores none yet: Claude then follows the reply mode chosen in Slack, if one was, else `automatic`. A stored reply mode can be changed but never cleared.

      - `BetaClaudeTagReplyModeAutomatic object`

        Claude reads along and joins in when it can help, and pauses on its own in quiet or busy channels.

        - `type: "automatic"`

      - `BetaClaudeTagReplyModeMentionOnly object`

        Claude replies only when it is @-mentioned.

        - `type: "mention_only"`

      - `BetaClaudeTagReplyModeAlwaysAwake object`

        Like `automatic`, but Claude never pauses on its own. Available where it is enabled for the channel.

        - `type: "always_awake"`

      - `BetaClaudeTagReplyModeThread object`

        Every new top-level message in the channel gets its own reply from Claude, in a thread under it. Available where it is enabled for the channel, and only once Claude has been used in the channel.

        - `type: "thread"`

  - `slack: BetaClaudeTagSlackWorkspaceIdentifiers`

    Slack's own identifier for the workspace.

    - `workspace_id: string`

      Slack's identifier for the workspace, starting with `T`, such as `T0123ABCD`.

  - `sources: BetaClaudeTagSettingSources`

    For each setting, the settings level its value in `settings` comes from.

    - `enabled: BetaClaudeTagSettingSource or null`

      The settings level `enabled` comes from.

      - `BetaClaudeTagSlackChannelSettingSource object`

        The value comes from the addressed Slack channel itself.

        - `type: "slack_channel"`

        - `slack_channel_id: string`

          The channel's identifier, starting with `slch_`.

      - `BetaClaudeTagSlackWorkspaceSettingSource object`

        The value comes from a Slack workspace of the organization.

        - `type: "slack_workspace"`

        - `slack_workspace_id: string`

          The workspace's identifier, starting with `slws_`.

      - `BetaClaudeTagSlackParentChannelSettingSource object`

        The value comes from the channel that a code channel was started from. A parent channel contributes `instructions` and `environment_id` only.

        - `type: "slack_parent_channel"`

        - `slack_channel_id: string`

          The parent channel's identifier, starting with `slch_`.

      - `BetaClaudeTagSlackDefaultSettingSource object`

        The value comes from the organization's Slack defaults, which have no identifier.

        - `type: "slack_default"`

      - `BetaClaudeTagDefaultSettingSource object`

        No settings level sets a value, and the built-in default applies.

        - `type: "default"`

      - `BetaClaudeTagSlackGridChannelSettingSource object`

        The value comes from the addressed channel as it is set up under another workspace of its Enterprise Grid: a channel shared across the Grid keeps one Slack channel identifier in every workspace that sees it.

        - `type: "slack_grid_channel"`

        - `slack: BetaClaudeTagSlackChannelIdentifiers`

          Slack's own identifiers for the channel under that other workspace.

          - `channel_id: string`

            Slack's identifier for the channel, starting with `C` or `G`, such as `C0456EFGH`.

            minLength: 2, maxLength: 32

          - `workspace_id: string`

            Slack's identifier for the workspace the channel is in, starting with `T`, such as `T0123ABCD`.

            minLength: 2, maxLength: 32

    - `environment_id: BetaClaudeTagSettingSource or null`

      The settings level `environment_id` comes from.

    - `guest_policy: BetaClaudeTagSettingSource or null`

      The settings level `guest_policy` comes from.

    - `instructions: array of BetaClaudeTagSettingSource`

      Every settings level that contributes text to `instructions`, broadest first, in the order their text is joined. Empty when none does.

      - `BetaClaudeTagSlackChannelSettingSource object`

        The value comes from the addressed Slack channel itself.

      - `BetaClaudeTagSlackWorkspaceSettingSource object`

        The value comes from a Slack workspace of the organization.

      - `BetaClaudeTagSlackParentChannelSettingSource object`

        The value comes from the channel that a code channel was started from. A parent channel contributes `instructions` and `environment_id` only.

      - `BetaClaudeTagSlackDefaultSettingSource object`

        The value comes from the organization's Slack defaults, which have no identifier.

      - `BetaClaudeTagDefaultSettingSource object`

        No settings level sets a value, and the built-in default applies.

      - `BetaClaudeTagSlackGridChannelSettingSource object`

        The value comes from the addressed channel as it is set up under another workspace of its Enterprise Grid: a channel shared across the Grid keeps one Slack channel identifier in every workspace that sees it.

    - `model: BetaClaudeTagSettingSource or null`

      The settings level `model` comes from.

    - `reply_mode: BetaClaudeTagSettingSource or null`

      The settings level `reply_mode` comes from: the channel when it stores one. With `include_inherited=true` and no stored mode it is `default`.

  - `updated_at: string`

    Time Claude Tag's record of the workspace last changed. It moves on every change to a setting, and can also move when something no response holds changes, so a later value says to read the workspace again, not that a setting changed. Attaching or detaching a Bundle does not by itself move it.

    format: date-time

- `next_page: string or null`

  Cursor for the next page. Null on the last page.

#### Errors

Any method can also return the general [HTTP errors](https://platform.claude.com/docs/en/api/errors?sdk=http).

Each code below is the value of `error.details.error_code` in the response body.

- `api_key_scope_missing` (HTTP status 403)

  The API key lacks the scope the request needs: `read:claude_tag` for a read, `write:claude_tag` for a change.

- `claude_tag_writes_not_enabled` (HTTP status 403)

  Changes through the Claude Tag API are not enabled for the organization.

- `compliance_configuration_restricted` (HTTP status 403)

  The organization's compliance configuration does not let Claude Tag store anything new.

- `organization_level_scoped_api_key_required` (HTTP status 403)

  The credential is not a scoped API key that is bound at the organization level.

#### Example

```bash
curl https://api.anthropic.com/v1/organizations/claude_tag/slack_workspaces \
    -H 'anthropic-version: 2026-10-21' \
    -H 'anthropic-beta: experimental-claude-tag-2026-10-21' \
    -H "Authorization: Bearer $ANTHROPIC_API_KEY"
```

##### Response (200)

```json
{
  "data": [
    {
      "id": "id",
      "created_at": "2019-12-27T18:11:19.117Z",
      "settings": {
        "enabled": true,
        "environment_id": "environment_id",
        "guest_policy": {
          "type": "allow"
        },
        "instructions": "instructions",
        "model": "model",
        "reply_mode": {
          "type": "automatic"
        }
      },
      "slack": {
        "workspace_id": "workspace_id"
      },
      "sources": {
        "enabled": {
          "slack_channel_id": "slack_channel_id",
          "type": "slack_channel"
        },
        "environment_id": {
          "slack_channel_id": "slack_channel_id",
          "type": "slack_channel"
        },
        "guest_policy": {
          "slack_channel_id": "slack_channel_id",
          "type": "slack_channel"
        },
        "instructions": [
          {
            "slack_channel_id": "slack_channel_id",
            "type": "slack_channel"
          }
        ],
        "model": {
          "slack_channel_id": "slack_channel_id",
          "type": "slack_channel"
        },
        "reply_mode": {
          "slack_channel_id": "slack_channel_id",
          "type": "slack_channel"
        }
      },
      "type": "slack_workspace",
      "updated_at": "2019-12-27T18:11:19.117Z"
    }
  ],
  "next_page": "next_page"
}
```

### Get Slack Workspace

**GET** `/v1/organizations/claude_tag/slack_workspaces/{id}`

Get one Slack workspace and its settings. By default `settings` holds what the workspace itself stores: a setting that is null there is not set on the workspace and is inherited. With `include_inherited=true`, `settings` holds what applies in the workspace once the organization's Slack defaults are taken into account, and the request fails with 503 rather than resolve against a settings level that could not be read. Either way `sources` names the settings level each value comes from.

#### Path parameters

- `id: string`

  The workspace's identifier, starting with `slws_`.

#### Query parameters

- `include_inherited: optional boolean`

  When `true`, `settings` holds what applies in the workspace once the organization's Slack defaults are taken into account, and every member of `sources` names the level a value comes from. When `false` or left out, `settings` holds what the workspace itself stores.

#### Headers

- `"anthropic-version": optional string`

  The version of the Claude API you want to use.

  Read more about versioning and our version history [here](https://platform.claude.com/docs/en/api/versioning?sdk=http).

- `"anthropic-beta": optional array of AnthropicBeta`

  This endpoint is in beta: requests must send `experimental-claude-tag-2026-10-21` in this header.

  - `string`

  - `"computer-use-2024-10-22"`

  - `"computer-use-2025-01-24"`

  - `"output-128k-2025-02-19"`

  - `"mcp-client-2025-04-04"`

  - `"mcp-client-2025-11-20"`

  - `"dev-full-thinking-2025-05-14"`

  - `"interleaved-thinking-2025-05-14"`

  - `"code-execution-2025-05-22"`

  - `"context-1m-2025-08-07"`

  - `"context-management-2025-06-27"`

  - `"model-context-window-exceeded-2025-08-26"`

  - `"fast-mode-2026-02-01"`

  - `"output-300k-2026-03-24"`

  - `"user-profiles-2026-03-24"`

  - `"user-profiles-2026-08-18"`

  - `"user-profiles-2026-09-04"`

  - `"advisor-tool-2026-03-01"`

  - `"managed-agents-2026-04-01"`

  - `"dreaming-2026-04-21"`

  - `"thinking-token-count-2026-05-13"`

  - `"server-side-fallback-2026-06-01"`

  - `"server-side-fallback-2026-07-01"`

  - `"fallback-credit-2026-06-01"`

  - `"fallback-credit-2026-07-01"`

  - `"agent-memory-2026-07-22"`

  - `"mid-conversation-tool-changes-2026-07-01"`

  - `"compact-2026-01-12"`

  - `"computer-use-2025-11-24"`

  - `"mcp-tunnels-2026-06-22"`

  - `"structured-outputs-2025-11-13"`

  - `"task-budgets-2026-03-13"`

  - `"thinking-display-updates-2026-08-18"`

  - `"mid-conversation-output-config-2026-07-01"`

  - `"thinking-binding-controls-2026-08-01"`

  - `"mid-conversation-system-clear-at-2026-08-21"`

  - `"compact-2026-09-04"`

  - `"inline-tools-2026-09-15"`

  - `"mcp-client-2026-09-15"`

  - `"ce-plugins-2026-09-01"`

  - `"spend-limit-reads-2026-09-26"`

  - `"telemetry-destinations-2026-08-11"`

  - `"webhooks-2026-10-07"`

  - `"admin-user-sign-out-2026-10-08"`

  - `"message-threads-2026-08-12"`

  - `"analytics-usage-cost-2026-08-24"`

  - `"experimental-claude-tag-2026-10-21"`

  - `"admin-ip-allowlist-2026-10-22"`

  - `"ce-claude-code-managed-settings-2026-10-06"`

  - `"ce-connectors-2026-09-16"`

  - `"ce-project-tags-2026-10-09"`

  - `"efs-2026-10-01"`

  - `"google-managed-data-controls-2026-09-01"`

  - `"mcp-client-2026-11-21"`

  - `"platform-efs-attestation-2026-11-05"`

  - `"resumption-2026-10-08"`

  - `"thinking-display-titles-2026-12-01"`

  - `"user-profiles-billing-2026-10-01"`

#### Returns

- `BetaClaudeTagSlackWorkspace object`

  A Slack workspace the organization has connected, itself or through its Slack Enterprise Grid, with the settings it stores or, with `include_inherited`, the settings that apply in it.

  - `type: "slack_workspace"`

  - `id: string`

    The workspace's identifier. Starts with `slws_`. It does not change for as long as the workspace is set up. A workspace that is removed and set up again has a new one, and the old one keeps returning 404; look the workspace up by its Slack identifier for the new one.

  - `created_at: string`

    Time the workspace was set up, by whichever route. It does not change for as long as `id` does not.

    format: date-time

  - `settings: BetaClaudeTagSettings`

    What the workspace itself stores or, with `include_inherited`, what applies in it. `sources` says which.

    - `enabled: boolean or null`

      Whether Claude is on. The nearest settings level that sets it decides.

    - `environment_id: string or null`

      The environment Claude's sessions run in, starting with `env_`, or the identifier of a self-hosted runner pool, starting with `ccpool_`. The nearest settings level that sets it decides.

    - `guest_policy: BetaClaudeTagGuestPolicy or null`

      What Claude does in a channel while a Slack guest is in it. The nearest settings level that sets it decides.

      - `BetaClaudeTagGuestPolicyAllow object`

        Claude answers in the channel.

        - `type: "allow"`

      - `BetaClaudeTagGuestPolicyRestrict object`

        Claude does not answer in the channel.

        - `type: "restrict"`

      - `BetaClaudeTagGuestPolicyChannelOnly object`

        Claude answers with only the Bundles attached to the channel itself.

        - `type: "channel_only"`

    - `instructions: string or null`

      Instructions for Claude. Instructions add up: the text of every settings level that sets it is joined, broadest first.

    - `model: string or null`

      The model Claude uses: a model identifier or the name of a model line. The nearest settings level that sets it decides. When none does, Claude uses the product's default model.

    - `reply_mode: BetaClaudeTagReplyMode or null`

      How Claude takes part in the channel. Only a channel stores one, and no settings level passes one on, so it is always null on a workspace. Null on a channel means the channel stores none yet: Claude then follows the reply mode chosen in Slack, if one was, else `automatic`. A stored reply mode can be changed but never cleared.

      - `BetaClaudeTagReplyModeAutomatic object`

        Claude reads along and joins in when it can help, and pauses on its own in quiet or busy channels.

        - `type: "automatic"`

      - `BetaClaudeTagReplyModeMentionOnly object`

        Claude replies only when it is @-mentioned.

        - `type: "mention_only"`

      - `BetaClaudeTagReplyModeAlwaysAwake object`

        Like `automatic`, but Claude never pauses on its own. Available where it is enabled for the channel.

        - `type: "always_awake"`

      - `BetaClaudeTagReplyModeThread object`

        Every new top-level message in the channel gets its own reply from Claude, in a thread under it. Available where it is enabled for the channel, and only once Claude has been used in the channel.

        - `type: "thread"`

  - `slack: BetaClaudeTagSlackWorkspaceIdentifiers`

    Slack's own identifier for the workspace.

    - `workspace_id: string`

      Slack's identifier for the workspace, starting with `T`, such as `T0123ABCD`.

  - `sources: BetaClaudeTagSettingSources`

    For each setting, the settings level its value in `settings` comes from.

    - `enabled: BetaClaudeTagSettingSource or null`

      The settings level `enabled` comes from.

      - `BetaClaudeTagSlackChannelSettingSource object`

        The value comes from the addressed Slack channel itself.

        - `type: "slack_channel"`

        - `slack_channel_id: string`

          The channel's identifier, starting with `slch_`.

      - `BetaClaudeTagSlackWorkspaceSettingSource object`

        The value comes from a Slack workspace of the organization.

        - `type: "slack_workspace"`

        - `slack_workspace_id: string`

          The workspace's identifier, starting with `slws_`.

      - `BetaClaudeTagSlackParentChannelSettingSource object`

        The value comes from the channel that a code channel was started from. A parent channel contributes `instructions` and `environment_id` only.

        - `type: "slack_parent_channel"`

        - `slack_channel_id: string`

          The parent channel's identifier, starting with `slch_`.

      - `BetaClaudeTagSlackDefaultSettingSource object`

        The value comes from the organization's Slack defaults, which have no identifier.

        - `type: "slack_default"`

      - `BetaClaudeTagDefaultSettingSource object`

        No settings level sets a value, and the built-in default applies.

        - `type: "default"`

      - `BetaClaudeTagSlackGridChannelSettingSource object`

        The value comes from the addressed channel as it is set up under another workspace of its Enterprise Grid: a channel shared across the Grid keeps one Slack channel identifier in every workspace that sees it.

        - `type: "slack_grid_channel"`

        - `slack: BetaClaudeTagSlackChannelIdentifiers`

          Slack's own identifiers for the channel under that other workspace.

          - `channel_id: string`

            Slack's identifier for the channel, starting with `C` or `G`, such as `C0456EFGH`.

            minLength: 2, maxLength: 32

          - `workspace_id: string`

            Slack's identifier for the workspace the channel is in, starting with `T`, such as `T0123ABCD`.

            minLength: 2, maxLength: 32

    - `environment_id: BetaClaudeTagSettingSource or null`

      The settings level `environment_id` comes from.

    - `guest_policy: BetaClaudeTagSettingSource or null`

      The settings level `guest_policy` comes from.

    - `instructions: array of BetaClaudeTagSettingSource`

      Every settings level that contributes text to `instructions`, broadest first, in the order their text is joined. Empty when none does.

      - `BetaClaudeTagSlackChannelSettingSource object`

        The value comes from the addressed Slack channel itself.

      - `BetaClaudeTagSlackWorkspaceSettingSource object`

        The value comes from a Slack workspace of the organization.

      - `BetaClaudeTagSlackParentChannelSettingSource object`

        The value comes from the channel that a code channel was started from. A parent channel contributes `instructions` and `environment_id` only.

      - `BetaClaudeTagSlackDefaultSettingSource object`

        The value comes from the organization's Slack defaults, which have no identifier.

      - `BetaClaudeTagDefaultSettingSource object`

        No settings level sets a value, and the built-in default applies.

      - `BetaClaudeTagSlackGridChannelSettingSource object`

        The value comes from the addressed channel as it is set up under another workspace of its Enterprise Grid: a channel shared across the Grid keeps one Slack channel identifier in every workspace that sees it.

    - `model: BetaClaudeTagSettingSource or null`

      The settings level `model` comes from.

    - `reply_mode: BetaClaudeTagSettingSource or null`

      The settings level `reply_mode` comes from: the channel when it stores one. With `include_inherited=true` and no stored mode it is `default`.

  - `updated_at: string`

    Time Claude Tag's record of the workspace last changed. It moves on every change to a setting, and can also move when something no response holds changes, so a later value says to read the workspace again, not that a setting changed. Attaching or detaching a Bundle does not by itself move it.

    format: date-time

#### Errors

Any method can also return the general [HTTP errors](https://platform.claude.com/docs/en/api/errors?sdk=http).

Each code below is the value of `error.details.error_code` in the response body.

- `api_key_scope_missing` (HTTP status 403)

  The API key lacks the scope the request needs: `read:claude_tag` for a read, `write:claude_tag` for a change.

- `claude_tag_writes_not_enabled` (HTTP status 403)

  Changes through the Claude Tag API are not enabled for the organization.

- `compliance_configuration_restricted` (HTTP status 403)

  The organization's compliance configuration does not let Claude Tag store anything new.

- `organization_level_scoped_api_key_required` (HTTP status 403)

  The credential is not a scoped API key that is bound at the organization level.

#### Example

```bash
curl https://api.anthropic.com/v1/organizations/claude_tag/slack_workspaces/$ID \
    -H 'anthropic-version: 2026-10-21' \
    -H 'anthropic-beta: experimental-claude-tag-2026-10-21' \
    -H "Authorization: Bearer $ANTHROPIC_API_KEY"
```

##### Response (200)

```json
{
  "id": "id",
  "created_at": "2019-12-27T18:11:19.117Z",
  "settings": {
    "enabled": true,
    "environment_id": "environment_id",
    "guest_policy": {
      "type": "allow"
    },
    "instructions": "instructions",
    "model": "model",
    "reply_mode": {
      "type": "automatic"
    }
  },
  "slack": {
    "workspace_id": "workspace_id"
  },
  "sources": {
    "enabled": {
      "slack_channel_id": "slack_channel_id",
      "type": "slack_channel"
    },
    "environment_id": {
      "slack_channel_id": "slack_channel_id",
      "type": "slack_channel"
    },
    "guest_policy": {
      "slack_channel_id": "slack_channel_id",
      "type": "slack_channel"
    },
    "instructions": [
      {
        "slack_channel_id": "slack_channel_id",
        "type": "slack_channel"
      }
    ],
    "model": {
      "slack_channel_id": "slack_channel_id",
      "type": "slack_channel"
    },
    "reply_mode": {
      "slack_channel_id": "slack_channel_id",
      "type": "slack_channel"
    }
  },
  "type": "slack_workspace",
  "updated_at": "2019-12-27T18:11:19.117Z"
}
```

### Update Slack Workspace

**POST** `/v1/organizations/claude_tag/slack_workspaces/{id}`

Change the settings a Slack workspace stores. The update is partial: a setting left out is unchanged, and a setting sent as null is cleared, so the workspace inherits it. If any value is refused, no setting in the request is stored.

#### Path parameters

- `id: string`

  The workspace's identifier, starting with `slws_`.

#### Headers

- `"anthropic-version": optional string`

  The version of the Claude API you want to use.

  Read more about versioning and our version history [here](https://platform.claude.com/docs/en/api/versioning?sdk=http).

- `"anthropic-beta": optional array of AnthropicBeta`

  This endpoint is in beta: requests must send `experimental-claude-tag-2026-10-21` in this header.

  - `string`

  - `"computer-use-2024-10-22"`

  - `"computer-use-2025-01-24"`

  - `"output-128k-2025-02-19"`

  - `"mcp-client-2025-04-04"`

  - `"mcp-client-2025-11-20"`

  - `"dev-full-thinking-2025-05-14"`

  - `"interleaved-thinking-2025-05-14"`

  - `"code-execution-2025-05-22"`

  - `"context-1m-2025-08-07"`

  - `"context-management-2025-06-27"`

  - `"model-context-window-exceeded-2025-08-26"`

  - `"fast-mode-2026-02-01"`

  - `"output-300k-2026-03-24"`

  - `"user-profiles-2026-03-24"`

  - `"user-profiles-2026-08-18"`

  - `"user-profiles-2026-09-04"`

  - `"advisor-tool-2026-03-01"`

  - `"managed-agents-2026-04-01"`

  - `"dreaming-2026-04-21"`

  - `"thinking-token-count-2026-05-13"`

  - `"server-side-fallback-2026-06-01"`

  - `"server-side-fallback-2026-07-01"`

  - `"fallback-credit-2026-06-01"`

  - `"fallback-credit-2026-07-01"`

  - `"agent-memory-2026-07-22"`

  - `"mid-conversation-tool-changes-2026-07-01"`

  - `"compact-2026-01-12"`

  - `"computer-use-2025-11-24"`

  - `"mcp-tunnels-2026-06-22"`

  - `"structured-outputs-2025-11-13"`

  - `"task-budgets-2026-03-13"`

  - `"thinking-display-updates-2026-08-18"`

  - `"mid-conversation-output-config-2026-07-01"`

  - `"thinking-binding-controls-2026-08-01"`

  - `"mid-conversation-system-clear-at-2026-08-21"`

  - `"compact-2026-09-04"`

  - `"inline-tools-2026-09-15"`

  - `"mcp-client-2026-09-15"`

  - `"ce-plugins-2026-09-01"`

  - `"spend-limit-reads-2026-09-26"`

  - `"telemetry-destinations-2026-08-11"`

  - `"webhooks-2026-10-07"`

  - `"admin-user-sign-out-2026-10-08"`

  - `"message-threads-2026-08-12"`

  - `"analytics-usage-cost-2026-08-24"`

  - `"experimental-claude-tag-2026-10-21"`

  - `"admin-ip-allowlist-2026-10-22"`

  - `"ce-claude-code-managed-settings-2026-10-06"`

  - `"ce-connectors-2026-09-16"`

  - `"ce-project-tags-2026-10-09"`

  - `"efs-2026-10-01"`

  - `"google-managed-data-controls-2026-09-01"`

  - `"mcp-client-2026-11-21"`

  - `"platform-efs-attestation-2026-11-05"`

  - `"resumption-2026-10-08"`

  - `"thinking-display-titles-2026-12-01"`

  - `"user-profiles-billing-2026-10-01"`

#### Body parameters

- `settings: BetaClaudeTagSettingsUpdate`

  The settings to change.

  - `enabled: optional boolean or null`

    Whether Claude is on. `true` on a channel turns Claude on in it even when its workspace stores `false`. Null clears it.

  - `environment_id: optional string or null`

    The environment Claude's sessions run in: the identifier of an active environment of the organization, starting with `env_`, or of a self-hosted runner pool of the organization that every member may use, starting with `ccpool_`. Null clears it.

    minLength: 1, maxLength: 64

  - `guest_policy: optional BetaClaudeTagGuestPolicy or null`

    What Claude does in a channel while a Slack guest is in it. Null clears it.

    - `BetaClaudeTagGuestPolicyAllow object`

      Claude answers in the channel.

      - `type: "allow"`

    - `BetaClaudeTagGuestPolicyRestrict object`

      Claude does not answer in the channel.

      - `type: "restrict"`

    - `BetaClaudeTagGuestPolicyChannelOnly object`

      Claude answers with only the Bundles attached to the channel itself.

      - `type: "channel_only"`

  - `instructions: optional string or null`

    Instructions for Claude, up to 8,192 characters after leading and trailing white space is trimmed. Null or blank text clears them.

  - `model: optional string or null`

    The model Claude uses: the identifier of a model, or the name of a model line, that the organization is entitled to for Claude Tag. Null clears it.

    minLength: 1, maxLength: 128

  - `reply_mode: optional BetaClaudeTagReplyMode or null`

    How Claude takes part in the channel: `automatic`, `mention_only`, `always_awake` or `thread`. Only a channel takes one: an update of a workspace that sends a value is refused, and one that sends null changes nothing. Null never clears it: sent to a channel that stores none it changes nothing, and sent to a channel that stores one it is refused, because a stored reply mode can be changed but never cleared; a caller that wants Claude's default behavior sends `automatic`.

    - `BetaClaudeTagReplyModeAutomatic object`

      Claude reads along and joins in when it can help, and pauses on its own in quiet or busy channels.

      - `type: "automatic"`

    - `BetaClaudeTagReplyModeMentionOnly object`

      Claude replies only when it is @-mentioned.

      - `type: "mention_only"`

    - `BetaClaudeTagReplyModeAlwaysAwake object`

      Like `automatic`, but Claude never pauses on its own. Available where it is enabled for the channel.

      - `type: "always_awake"`

    - `BetaClaudeTagReplyModeThread object`

      Every new top-level message in the channel gets its own reply from Claude, in a thread under it. Available where it is enabled for the channel, and only once Claude has been used in the channel.

      - `type: "thread"`

#### Returns

- `BetaClaudeTagSlackWorkspace object`

  A Slack workspace the organization has connected, itself or through its Slack Enterprise Grid, with the settings it stores or, with `include_inherited`, the settings that apply in it.

  - `type: "slack_workspace"`

  - `id: string`

    The workspace's identifier. Starts with `slws_`. It does not change for as long as the workspace is set up. A workspace that is removed and set up again has a new one, and the old one keeps returning 404; look the workspace up by its Slack identifier for the new one.

  - `created_at: string`

    Time the workspace was set up, by whichever route. It does not change for as long as `id` does not.

    format: date-time

  - `settings: BetaClaudeTagSettings`

    What the workspace itself stores or, with `include_inherited`, what applies in it. `sources` says which.

    - `enabled: boolean or null`

      Whether Claude is on. The nearest settings level that sets it decides.

    - `environment_id: string or null`

      The environment Claude's sessions run in, starting with `env_`, or the identifier of a self-hosted runner pool, starting with `ccpool_`. The nearest settings level that sets it decides.

    - `guest_policy: BetaClaudeTagGuestPolicy or null`

      What Claude does in a channel while a Slack guest is in it. The nearest settings level that sets it decides.

      - `BetaClaudeTagGuestPolicyAllow object`

        Claude answers in the channel.

        - `type: "allow"`

      - `BetaClaudeTagGuestPolicyRestrict object`

        Claude does not answer in the channel.

        - `type: "restrict"`

      - `BetaClaudeTagGuestPolicyChannelOnly object`

        Claude answers with only the Bundles attached to the channel itself.

        - `type: "channel_only"`

    - `instructions: string or null`

      Instructions for Claude. Instructions add up: the text of every settings level that sets it is joined, broadest first.

    - `model: string or null`

      The model Claude uses: a model identifier or the name of a model line. The nearest settings level that sets it decides. When none does, Claude uses the product's default model.

    - `reply_mode: BetaClaudeTagReplyMode or null`

      How Claude takes part in the channel. Only a channel stores one, and no settings level passes one on, so it is always null on a workspace. Null on a channel means the channel stores none yet: Claude then follows the reply mode chosen in Slack, if one was, else `automatic`. A stored reply mode can be changed but never cleared.

      - `BetaClaudeTagReplyModeAutomatic object`

        Claude reads along and joins in when it can help, and pauses on its own in quiet or busy channels.

        - `type: "automatic"`

      - `BetaClaudeTagReplyModeMentionOnly object`

        Claude replies only when it is @-mentioned.

        - `type: "mention_only"`

      - `BetaClaudeTagReplyModeAlwaysAwake object`

        Like `automatic`, but Claude never pauses on its own. Available where it is enabled for the channel.

        - `type: "always_awake"`

      - `BetaClaudeTagReplyModeThread object`

        Every new top-level message in the channel gets its own reply from Claude, in a thread under it. Available where it is enabled for the channel, and only once Claude has been used in the channel.

        - `type: "thread"`

  - `slack: BetaClaudeTagSlackWorkspaceIdentifiers`

    Slack's own identifier for the workspace.

    - `workspace_id: string`

      Slack's identifier for the workspace, starting with `T`, such as `T0123ABCD`.

  - `sources: BetaClaudeTagSettingSources`

    For each setting, the settings level its value in `settings` comes from.

    - `enabled: BetaClaudeTagSettingSource or null`

      The settings level `enabled` comes from.

      - `BetaClaudeTagSlackChannelSettingSource object`

        The value comes from the addressed Slack channel itself.

        - `type: "slack_channel"`

        - `slack_channel_id: string`

          The channel's identifier, starting with `slch_`.

      - `BetaClaudeTagSlackWorkspaceSettingSource object`

        The value comes from a Slack workspace of the organization.

        - `type: "slack_workspace"`

        - `slack_workspace_id: string`

          The workspace's identifier, starting with `slws_`.

      - `BetaClaudeTagSlackParentChannelSettingSource object`

        The value comes from the channel that a code channel was started from. A parent channel contributes `instructions` and `environment_id` only.

        - `type: "slack_parent_channel"`

        - `slack_channel_id: string`

          The parent channel's identifier, starting with `slch_`.

      - `BetaClaudeTagSlackDefaultSettingSource object`

        The value comes from the organization's Slack defaults, which have no identifier.

        - `type: "slack_default"`

      - `BetaClaudeTagDefaultSettingSource object`

        No settings level sets a value, and the built-in default applies.

        - `type: "default"`

      - `BetaClaudeTagSlackGridChannelSettingSource object`

        The value comes from the addressed channel as it is set up under another workspace of its Enterprise Grid: a channel shared across the Grid keeps one Slack channel identifier in every workspace that sees it.

        - `type: "slack_grid_channel"`

        - `slack: BetaClaudeTagSlackChannelIdentifiers`

          Slack's own identifiers for the channel under that other workspace.

          - `channel_id: string`

            Slack's identifier for the channel, starting with `C` or `G`, such as `C0456EFGH`.

            minLength: 2, maxLength: 32

          - `workspace_id: string`

            Slack's identifier for the workspace the channel is in, starting with `T`, such as `T0123ABCD`.

            minLength: 2, maxLength: 32

    - `environment_id: BetaClaudeTagSettingSource or null`

      The settings level `environment_id` comes from.

    - `guest_policy: BetaClaudeTagSettingSource or null`

      The settings level `guest_policy` comes from.

    - `instructions: array of BetaClaudeTagSettingSource`

      Every settings level that contributes text to `instructions`, broadest first, in the order their text is joined. Empty when none does.

      - `BetaClaudeTagSlackChannelSettingSource object`

        The value comes from the addressed Slack channel itself.

      - `BetaClaudeTagSlackWorkspaceSettingSource object`

        The value comes from a Slack workspace of the organization.

      - `BetaClaudeTagSlackParentChannelSettingSource object`

        The value comes from the channel that a code channel was started from. A parent channel contributes `instructions` and `environment_id` only.

      - `BetaClaudeTagSlackDefaultSettingSource object`

        The value comes from the organization's Slack defaults, which have no identifier.

      - `BetaClaudeTagDefaultSettingSource object`

        No settings level sets a value, and the built-in default applies.

      - `BetaClaudeTagSlackGridChannelSettingSource object`

        The value comes from the addressed channel as it is set up under another workspace of its Enterprise Grid: a channel shared across the Grid keeps one Slack channel identifier in every workspace that sees it.

    - `model: BetaClaudeTagSettingSource or null`

      The settings level `model` comes from.

    - `reply_mode: BetaClaudeTagSettingSource or null`

      The settings level `reply_mode` comes from: the channel when it stores one. With `include_inherited=true` and no stored mode it is `default`.

  - `updated_at: string`

    Time Claude Tag's record of the workspace last changed. It moves on every change to a setting, and can also move when something no response holds changes, so a later value says to read the workspace again, not that a setting changed. Attaching or detaching a Bundle does not by itself move it.

    format: date-time

#### Errors

Any method can also return the general [HTTP errors](https://platform.claude.com/docs/en/api/errors?sdk=http).

Each code below is the value of `error.details.error_code` in the response body.

- `api_key_scope_missing` (HTTP status 403)

  The API key lacks the scope the request needs: `read:claude_tag` for a read, `write:claude_tag` for a change.

- `claude_tag_writes_not_enabled` (HTTP status 403)

  Changes through the Claude Tag API are not enabled for the organization.

- `compliance_configuration_restricted` (HTTP status 403)

  The organization's compliance configuration does not let Claude Tag store anything new.

- `organization_level_scoped_api_key_required` (HTTP status 403)

  The credential is not a scoped API key that is bound at the organization level.

- `environment_not_found` (HTTP status 404)

  `settings.environment_id` names no Environment within the organization's reach.

- `slack_channel_set_up_environment_not_found` (HTTP status 404)

  `settings.environment_id` names no Environment within the organization's reach, and the request had set the channel up by then. The channel stays set up with every setting unset.

- `slack_channel_set_up_settings_conflict` (HTTP status 409)

  The request set the channel up, and something else then changed the channel or removed it. Nothing of `settings` was stored.

#### Example

```bash
curl https://api.anthropic.com/v1/organizations/claude_tag/slack_workspaces/$ID \
    -H 'Content-Type: application/json' \
    -H 'anthropic-version: 2026-10-21' \
    -H 'anthropic-beta: experimental-claude-tag-2026-10-21' \
    -H "Authorization: Bearer $ANTHROPIC_API_KEY" \
    -d '{
          "settings": {
            "enabled": true,
            "instructions": "Keep replies short."
          }
        }'
```

##### Response (200)

```json
{
  "id": "id",
  "created_at": "2019-12-27T18:11:19.117Z",
  "settings": {
    "enabled": true,
    "environment_id": "environment_id",
    "guest_policy": {
      "type": "allow"
    },
    "instructions": "instructions",
    "model": "model",
    "reply_mode": {
      "type": "automatic"
    }
  },
  "slack": {
    "workspace_id": "workspace_id"
  },
  "sources": {
    "enabled": {
      "slack_channel_id": "slack_channel_id",
      "type": "slack_channel"
    },
    "environment_id": {
      "slack_channel_id": "slack_channel_id",
      "type": "slack_channel"
    },
    "guest_policy": {
      "slack_channel_id": "slack_channel_id",
      "type": "slack_channel"
    },
    "instructions": [
      {
        "slack_channel_id": "slack_channel_id",
        "type": "slack_channel"
      }
    ],
    "model": {
      "slack_channel_id": "slack_channel_id",
      "type": "slack_channel"
    },
    "reply_mode": {
      "slack_channel_id": "slack_channel_id",
      "type": "slack_channel"
    }
  },
  "type": "slack_workspace",
  "updated_at": "2019-12-27T18:11:19.117Z"
}
```

## Claude Tag › Bundles

### List Bundles

**GET** `/v1/organizations/claude_tag/bundles`

List the organization's Bundles, newest first by `created_at`. A Bundle that Claude Tag manages for itself is not listed.

#### Query parameters

- `limit: optional number`

  Number of items to return per page, between 1 and 100. Defaults to 20.

  format: int32, maximum: 100

- `page: optional string`

  Opaque cursor from a previous response's `next_page`.

#### Headers

- `"anthropic-version": optional string`

  The version of the Claude API you want to use.

  Read more about versioning and our version history [here](https://platform.claude.com/docs/en/api/versioning?sdk=http).

- `"anthropic-beta": optional array of AnthropicBeta`

  This endpoint is in beta: requests must send `experimental-claude-tag-2026-10-21` in this header.

  - `string`

  - `"computer-use-2024-10-22"`

  - `"computer-use-2025-01-24"`

  - `"output-128k-2025-02-19"`

  - `"mcp-client-2025-04-04"`

  - `"mcp-client-2025-11-20"`

  - `"dev-full-thinking-2025-05-14"`

  - `"interleaved-thinking-2025-05-14"`

  - `"code-execution-2025-05-22"`

  - `"context-1m-2025-08-07"`

  - `"context-management-2025-06-27"`

  - `"model-context-window-exceeded-2025-08-26"`

  - `"fast-mode-2026-02-01"`

  - `"output-300k-2026-03-24"`

  - `"user-profiles-2026-03-24"`

  - `"user-profiles-2026-08-18"`

  - `"user-profiles-2026-09-04"`

  - `"advisor-tool-2026-03-01"`

  - `"managed-agents-2026-04-01"`

  - `"dreaming-2026-04-21"`

  - `"thinking-token-count-2026-05-13"`

  - `"server-side-fallback-2026-06-01"`

  - `"server-side-fallback-2026-07-01"`

  - `"fallback-credit-2026-06-01"`

  - `"fallback-credit-2026-07-01"`

  - `"agent-memory-2026-07-22"`

  - `"mid-conversation-tool-changes-2026-07-01"`

  - `"compact-2026-01-12"`

  - `"computer-use-2025-11-24"`

  - `"mcp-tunnels-2026-06-22"`

  - `"structured-outputs-2025-11-13"`

  - `"task-budgets-2026-03-13"`

  - `"thinking-display-updates-2026-08-18"`

  - `"mid-conversation-output-config-2026-07-01"`

  - `"thinking-binding-controls-2026-08-01"`

  - `"mid-conversation-system-clear-at-2026-08-21"`

  - `"compact-2026-09-04"`

  - `"inline-tools-2026-09-15"`

  - `"mcp-client-2026-09-15"`

  - `"ce-plugins-2026-09-01"`

  - `"spend-limit-reads-2026-09-26"`

  - `"telemetry-destinations-2026-08-11"`

  - `"webhooks-2026-10-07"`

  - `"admin-user-sign-out-2026-10-08"`

  - `"message-threads-2026-08-12"`

  - `"analytics-usage-cost-2026-08-24"`

  - `"experimental-claude-tag-2026-10-21"`

  - `"admin-ip-allowlist-2026-10-22"`

  - `"ce-claude-code-managed-settings-2026-10-06"`

  - `"ce-connectors-2026-09-16"`

  - `"ce-project-tags-2026-10-09"`

  - `"efs-2026-10-01"`

  - `"google-managed-data-controls-2026-09-01"`

  - `"mcp-client-2026-11-21"`

  - `"platform-efs-attestation-2026-11-05"`

  - `"resumption-2026-10-08"`

  - `"thinking-display-titles-2026-12-01"`

  - `"user-profiles-billing-2026-10-01"`

#### Returns

- `data: array of BetaClaudeTagBundle`

  Bundles on this page, newest first.

  - `type: "bundle"`

  - `id: string`

    The Bundle's identifier. Starts with `capp_`.

  - `created_at: string`

    Time the Bundle was created.

    format: date-time

  - `description: string or null`

    What the Bundle is for. Null when it has none.

  - `display_name: string`

    The Bundle's name. Always set.

  - `instructions: string or null`

    Instructions for Claude, added to the instructions of every session that can use the Bundle. Null when it has none.

  - `updated_at: string`

    Time of the last change to the Bundle.

    format: date-time

- `next_page: string or null`

  Cursor for the next page. Null on the last page.

#### Errors

Any method can also return the general [HTTP errors](https://platform.claude.com/docs/en/api/errors?sdk=http).

Each code below is the value of `error.details.error_code` in the response body.

- `api_key_scope_missing` (HTTP status 403)

  The API key lacks the scope the request needs: `read:claude_tag` for a read, `write:claude_tag` for a change.

- `claude_tag_writes_not_enabled` (HTTP status 403)

  Changes through the Claude Tag API are not enabled for the organization.

- `compliance_configuration_restricted` (HTTP status 403)

  The organization's compliance configuration does not let Claude Tag store anything new.

- `organization_level_scoped_api_key_required` (HTTP status 403)

  The credential is not a scoped API key that is bound at the organization level.

#### Example

```bash
curl https://api.anthropic.com/v1/organizations/claude_tag/bundles \
    -H 'anthropic-version: 2026-10-21' \
    -H 'anthropic-beta: experimental-claude-tag-2026-10-21' \
    -H "Authorization: Bearer $ANTHROPIC_API_KEY"
```

##### Response (200)

```json
{
  "data": [
    {
      "id": "id",
      "created_at": "2019-12-27T18:11:19.117Z",
      "description": "description",
      "display_name": "display_name",
      "instructions": "instructions",
      "type": "bundle",
      "updated_at": "2019-12-27T18:11:19.117Z"
    }
  ],
  "next_page": "next_page"
}
```

### Create Bundle

**POST** `/v1/organizations/claude_tag/bundles`

Create a Bundle. The new Bundle grants nothing and is not attached to anything. Two Bundles can have the same `display_name`, so sending the request again creates a second Bundle. After a timeout or a 5xx error, wait briefly, then list the Bundles before you send the request again. The request returns 400 if the organization already has 400 or more Bundles.

#### Headers

- `"anthropic-version": optional string`

  The version of the Claude API you want to use.

  Read more about versioning and our version history [here](https://platform.claude.com/docs/en/api/versioning?sdk=http).

- `"anthropic-beta": optional array of AnthropicBeta`

  This endpoint is in beta: requests must send `experimental-claude-tag-2026-10-21` in this header.

  - `string`

  - `"computer-use-2024-10-22"`

  - `"computer-use-2025-01-24"`

  - `"output-128k-2025-02-19"`

  - `"mcp-client-2025-04-04"`

  - `"mcp-client-2025-11-20"`

  - `"dev-full-thinking-2025-05-14"`

  - `"interleaved-thinking-2025-05-14"`

  - `"code-execution-2025-05-22"`

  - `"context-1m-2025-08-07"`

  - `"context-management-2025-06-27"`

  - `"model-context-window-exceeded-2025-08-26"`

  - `"fast-mode-2026-02-01"`

  - `"output-300k-2026-03-24"`

  - `"user-profiles-2026-03-24"`

  - `"user-profiles-2026-08-18"`

  - `"user-profiles-2026-09-04"`

  - `"advisor-tool-2026-03-01"`

  - `"managed-agents-2026-04-01"`

  - `"dreaming-2026-04-21"`

  - `"thinking-token-count-2026-05-13"`

  - `"server-side-fallback-2026-06-01"`

  - `"server-side-fallback-2026-07-01"`

  - `"fallback-credit-2026-06-01"`

  - `"fallback-credit-2026-07-01"`

  - `"agent-memory-2026-07-22"`

  - `"mid-conversation-tool-changes-2026-07-01"`

  - `"compact-2026-01-12"`

  - `"computer-use-2025-11-24"`

  - `"mcp-tunnels-2026-06-22"`

  - `"structured-outputs-2025-11-13"`

  - `"task-budgets-2026-03-13"`

  - `"thinking-display-updates-2026-08-18"`

  - `"mid-conversation-output-config-2026-07-01"`

  - `"thinking-binding-controls-2026-08-01"`

  - `"mid-conversation-system-clear-at-2026-08-21"`

  - `"compact-2026-09-04"`

  - `"inline-tools-2026-09-15"`

  - `"mcp-client-2026-09-15"`

  - `"ce-plugins-2026-09-01"`

  - `"spend-limit-reads-2026-09-26"`

  - `"telemetry-destinations-2026-08-11"`

  - `"webhooks-2026-10-07"`

  - `"admin-user-sign-out-2026-10-08"`

  - `"message-threads-2026-08-12"`

  - `"analytics-usage-cost-2026-08-24"`

  - `"experimental-claude-tag-2026-10-21"`

  - `"admin-ip-allowlist-2026-10-22"`

  - `"ce-claude-code-managed-settings-2026-10-06"`

  - `"ce-connectors-2026-09-16"`

  - `"ce-project-tags-2026-10-09"`

  - `"efs-2026-10-01"`

  - `"google-managed-data-controls-2026-09-01"`

  - `"mcp-client-2026-11-21"`

  - `"platform-efs-attestation-2026-11-05"`

  - `"resumption-2026-10-08"`

  - `"thinking-display-titles-2026-12-01"`

  - `"user-profiles-billing-2026-10-01"`

#### Body parameters

- `display_name: string`

  The Bundle's name: a single line of up to 200 bytes (UTF-8) that is not blank. Another Bundle can have the same name.

- `description: optional string or null`

  What the Bundle is for, up to 2,000 bytes (UTF-8). Leading and trailing white space is removed. If null or blank, the Bundle has no description.

- `instructions: optional string or null`

  Instructions for Claude, up to 10,000 bytes (UTF-8), added to the instructions of every session that can use the Bundle. If null or empty, the Bundle has no instructions.

#### Returns

- `BetaClaudeTagBundle object`

  A named set of access that Claude can use in a Slack channel or a Slack workspace: connectors, Plugins, repositories, credentials, and domains. You can create and edit a Bundle in claude.ai or through this API. You can change its connectors or delete the Bundle only in claude.ai.

  - `type: "bundle"`

  - `id: string`

    The Bundle's identifier. Starts with `capp_`.

  - `created_at: string`

    Time the Bundle was created.

    format: date-time

  - `description: string or null`

    What the Bundle is for. Null when it has none.

  - `display_name: string`

    The Bundle's name. Always set.

  - `instructions: string or null`

    Instructions for Claude, added to the instructions of every session that can use the Bundle. Null when it has none.

  - `updated_at: string`

    Time of the last change to the Bundle.

    format: date-time

#### Errors

Any method can also return the general [HTTP errors](https://platform.claude.com/docs/en/api/errors?sdk=http).

Each code below is the value of `error.details.error_code` in the response body.

- `bundle_limit_exceeded` (HTTP status 400)

  The organization has reached the limit on Bundles.

- `cmek_not_ruled_out` (HTTP status 400)

  The request is not supported for an organization that may use customer-managed encryption keys.

- `cmek_operation_unsupported` (HTTP status 400)

  The request is not supported for an organization that uses customer-managed encryption keys.

- `api_key_scope_missing` (HTTP status 403)

  The API key lacks the scope the request needs: `read:claude_tag` for a read, `write:claude_tag` for a change.

- `claude_tag_writes_not_enabled` (HTTP status 403)

  Changes through the Claude Tag API are not enabled for the organization.

- `compliance_configuration_restricted` (HTTP status 403)

  The organization's compliance configuration does not let Claude Tag store anything new.

- `organization_level_scoped_api_key_required` (HTTP status 403)

  The credential is not a scoped API key that is bound at the organization level.

- `remote_sessions_not_enabled` (HTTP status 403)

  Remote sessions are not enabled for the organization.

#### Example

```bash
curl https://api.anthropic.com/v1/organizations/claude_tag/bundles \
    -H 'Content-Type: application/json' \
    -H 'anthropic-version: 2026-10-21' \
    -H 'anthropic-beta: experimental-claude-tag-2026-10-21' \
    -H "Authorization: Bearer $ANTHROPIC_API_KEY" \
    -d '{
          "display_name": "display_name"
        }'
```

##### Response (200)

```json
{
  "id": "id",
  "created_at": "2019-12-27T18:11:19.117Z",
  "description": "description",
  "display_name": "display_name",
  "instructions": "instructions",
  "type": "bundle",
  "updated_at": "2019-12-27T18:11:19.117Z"
}
```

### Get Bundle

**GET** `/v1/organizations/claude_tag/bundles/{bundle_id}`

Get one Bundle. What the Bundle grants is not returned. Get Bundle Plugins, Get Bundle Repositories, List Bundle Credentials, and List Bundle Domains return its Plugins, repositories, credentials (without any secret), and domains.

#### Path parameters

- `bundle_id: string`

  The Bundle's identifier, starting with `capp_`.

#### Headers

- `"anthropic-version": optional string`

  The version of the Claude API you want to use.

  Read more about versioning and our version history [here](https://platform.claude.com/docs/en/api/versioning?sdk=http).

- `"anthropic-beta": optional array of AnthropicBeta`

  This endpoint is in beta: requests must send `experimental-claude-tag-2026-10-21` in this header.

  - `string`

  - `"computer-use-2024-10-22"`

  - `"computer-use-2025-01-24"`

  - `"output-128k-2025-02-19"`

  - `"mcp-client-2025-04-04"`

  - `"mcp-client-2025-11-20"`

  - `"dev-full-thinking-2025-05-14"`

  - `"interleaved-thinking-2025-05-14"`

  - `"code-execution-2025-05-22"`

  - `"context-1m-2025-08-07"`

  - `"context-management-2025-06-27"`

  - `"model-context-window-exceeded-2025-08-26"`

  - `"fast-mode-2026-02-01"`

  - `"output-300k-2026-03-24"`

  - `"user-profiles-2026-03-24"`

  - `"user-profiles-2026-08-18"`

  - `"user-profiles-2026-09-04"`

  - `"advisor-tool-2026-03-01"`

  - `"managed-agents-2026-04-01"`

  - `"dreaming-2026-04-21"`

  - `"thinking-token-count-2026-05-13"`

  - `"server-side-fallback-2026-06-01"`

  - `"server-side-fallback-2026-07-01"`

  - `"fallback-credit-2026-06-01"`

  - `"fallback-credit-2026-07-01"`

  - `"agent-memory-2026-07-22"`

  - `"mid-conversation-tool-changes-2026-07-01"`

  - `"compact-2026-01-12"`

  - `"computer-use-2025-11-24"`

  - `"mcp-tunnels-2026-06-22"`

  - `"structured-outputs-2025-11-13"`

  - `"task-budgets-2026-03-13"`

  - `"thinking-display-updates-2026-08-18"`

  - `"mid-conversation-output-config-2026-07-01"`

  - `"thinking-binding-controls-2026-08-01"`

  - `"mid-conversation-system-clear-at-2026-08-21"`

  - `"compact-2026-09-04"`

  - `"inline-tools-2026-09-15"`

  - `"mcp-client-2026-09-15"`

  - `"ce-plugins-2026-09-01"`

  - `"spend-limit-reads-2026-09-26"`

  - `"telemetry-destinations-2026-08-11"`

  - `"webhooks-2026-10-07"`

  - `"admin-user-sign-out-2026-10-08"`

  - `"message-threads-2026-08-12"`

  - `"analytics-usage-cost-2026-08-24"`

  - `"experimental-claude-tag-2026-10-21"`

  - `"admin-ip-allowlist-2026-10-22"`

  - `"ce-claude-code-managed-settings-2026-10-06"`

  - `"ce-connectors-2026-09-16"`

  - `"ce-project-tags-2026-10-09"`

  - `"efs-2026-10-01"`

  - `"google-managed-data-controls-2026-09-01"`

  - `"mcp-client-2026-11-21"`

  - `"platform-efs-attestation-2026-11-05"`

  - `"resumption-2026-10-08"`

  - `"thinking-display-titles-2026-12-01"`

  - `"user-profiles-billing-2026-10-01"`

#### Returns

- `BetaClaudeTagBundle object`

  A named set of access that Claude can use in a Slack channel or a Slack workspace: connectors, Plugins, repositories, credentials, and domains. You can create and edit a Bundle in claude.ai or through this API. You can change its connectors or delete the Bundle only in claude.ai.

  - `type: "bundle"`

  - `id: string`

    The Bundle's identifier. Starts with `capp_`.

  - `created_at: string`

    Time the Bundle was created.

    format: date-time

  - `description: string or null`

    What the Bundle is for. Null when it has none.

  - `display_name: string`

    The Bundle's name. Always set.

  - `instructions: string or null`

    Instructions for Claude, added to the instructions of every session that can use the Bundle. Null when it has none.

  - `updated_at: string`

    Time of the last change to the Bundle.

    format: date-time

#### Errors

Any method can also return the general [HTTP errors](https://platform.claude.com/docs/en/api/errors?sdk=http).

Each code below is the value of `error.details.error_code` in the response body.

- `api_key_scope_missing` (HTTP status 403)

  The API key lacks the scope the request needs: `read:claude_tag` for a read, `write:claude_tag` for a change.

- `claude_tag_writes_not_enabled` (HTTP status 403)

  Changes through the Claude Tag API are not enabled for the organization.

- `compliance_configuration_restricted` (HTTP status 403)

  The organization's compliance configuration does not let Claude Tag store anything new.

- `organization_level_scoped_api_key_required` (HTTP status 403)

  The credential is not a scoped API key that is bound at the organization level.

#### Example

```bash
curl https://api.anthropic.com/v1/organizations/claude_tag/bundles/$BUNDLE_ID \
    -H 'anthropic-version: 2026-10-21' \
    -H 'anthropic-beta: experimental-claude-tag-2026-10-21' \
    -H "Authorization: Bearer $ANTHROPIC_API_KEY"
```

##### Response (200)

```json
{
  "id": "id",
  "created_at": "2019-12-27T18:11:19.117Z",
  "description": "description",
  "display_name": "display_name",
  "instructions": "instructions",
  "type": "bundle",
  "updated_at": "2019-12-27T18:11:19.117Z"
}
```

### Update Bundle

**POST** `/v1/organizations/claude_tag/bundles/{bundle_id}`

Change a Bundle's name, description, or instructions. The update is partial: a field left out is unchanged. To clear `description` or `instructions`, send null or an empty string. The later of two updates wins. Sessions that start after the change use the new instructions; sessions already running keep the ones they started with. Some Bundles are managed in claude.ai, and an update of one returns 400.

#### Path parameters

- `bundle_id: string`

  The Bundle's identifier, starting with `capp_`.

#### Headers

- `"anthropic-version": optional string`

  The version of the Claude API you want to use.

  Read more about versioning and our version history [here](https://platform.claude.com/docs/en/api/versioning?sdk=http).

- `"anthropic-beta": optional array of AnthropicBeta`

  This endpoint is in beta: requests must send `experimental-claude-tag-2026-10-21` in this header.

  - `string`

  - `"computer-use-2024-10-22"`

  - `"computer-use-2025-01-24"`

  - `"output-128k-2025-02-19"`

  - `"mcp-client-2025-04-04"`

  - `"mcp-client-2025-11-20"`

  - `"dev-full-thinking-2025-05-14"`

  - `"interleaved-thinking-2025-05-14"`

  - `"code-execution-2025-05-22"`

  - `"context-1m-2025-08-07"`

  - `"context-management-2025-06-27"`

  - `"model-context-window-exceeded-2025-08-26"`

  - `"fast-mode-2026-02-01"`

  - `"output-300k-2026-03-24"`

  - `"user-profiles-2026-03-24"`

  - `"user-profiles-2026-08-18"`

  - `"user-profiles-2026-09-04"`

  - `"advisor-tool-2026-03-01"`

  - `"managed-agents-2026-04-01"`

  - `"dreaming-2026-04-21"`

  - `"thinking-token-count-2026-05-13"`

  - `"server-side-fallback-2026-06-01"`

  - `"server-side-fallback-2026-07-01"`

  - `"fallback-credit-2026-06-01"`

  - `"fallback-credit-2026-07-01"`

  - `"agent-memory-2026-07-22"`

  - `"mid-conversation-tool-changes-2026-07-01"`

  - `"compact-2026-01-12"`

  - `"computer-use-2025-11-24"`

  - `"mcp-tunnels-2026-06-22"`

  - `"structured-outputs-2025-11-13"`

  - `"task-budgets-2026-03-13"`

  - `"thinking-display-updates-2026-08-18"`

  - `"mid-conversation-output-config-2026-07-01"`

  - `"thinking-binding-controls-2026-08-01"`

  - `"mid-conversation-system-clear-at-2026-08-21"`

  - `"compact-2026-09-04"`

  - `"inline-tools-2026-09-15"`

  - `"mcp-client-2026-09-15"`

  - `"ce-plugins-2026-09-01"`

  - `"spend-limit-reads-2026-09-26"`

  - `"telemetry-destinations-2026-08-11"`

  - `"webhooks-2026-10-07"`

  - `"admin-user-sign-out-2026-10-08"`

  - `"message-threads-2026-08-12"`

  - `"analytics-usage-cost-2026-08-24"`

  - `"experimental-claude-tag-2026-10-21"`

  - `"admin-ip-allowlist-2026-10-22"`

  - `"ce-claude-code-managed-settings-2026-10-06"`

  - `"ce-connectors-2026-09-16"`

  - `"ce-project-tags-2026-10-09"`

  - `"efs-2026-10-01"`

  - `"google-managed-data-controls-2026-09-01"`

  - `"mcp-client-2026-11-21"`

  - `"platform-efs-attestation-2026-11-05"`

  - `"resumption-2026-10-08"`

  - `"thinking-display-titles-2026-12-01"`

  - `"user-profiles-billing-2026-10-01"`

#### Body parameters

- `description: optional string or null`

  What the Bundle is for, up to 2,000 bytes (UTF-8). Leading and trailing white space is removed. Null or blank clears it.

- `display_name: optional string`

  The Bundle's name: a single line of up to 200 bytes (UTF-8) that is not blank. Another Bundle can have the same name.

- `instructions: optional string or null`

  Instructions for Claude, up to 10,000 bytes (UTF-8), added to the instructions of every session that can use the Bundle. Null or an empty string clears them.

#### Returns

- `BetaClaudeTagBundle object`

  A named set of access that Claude can use in a Slack channel or a Slack workspace: connectors, Plugins, repositories, credentials, and domains. You can create and edit a Bundle in claude.ai or through this API. You can change its connectors or delete the Bundle only in claude.ai.

  - `type: "bundle"`

  - `id: string`

    The Bundle's identifier. Starts with `capp_`.

  - `created_at: string`

    Time the Bundle was created.

    format: date-time

  - `description: string or null`

    What the Bundle is for. Null when it has none.

  - `display_name: string`

    The Bundle's name. Always set.

  - `instructions: string or null`

    Instructions for Claude, added to the instructions of every session that can use the Bundle. Null when it has none.

  - `updated_at: string`

    Time of the last change to the Bundle.

    format: date-time

#### Errors

Any method can also return the general [HTTP errors](https://platform.claude.com/docs/en/api/errors?sdk=http).

Each code below is the value of `error.details.error_code` in the response body.

- `bundle_attachment_not_supported` (HTTP status 400)

  The Bundle has an attachment this API does not support editing, so the Bundle can be changed only in claude.ai.

- `bundle_on_call` (HTTP status 400)

  This Bundle is managed in claude.ai and can't be changed through the API.

- `cmek_not_ruled_out` (HTTP status 400)

  The request is not supported for an organization that may use customer-managed encryption keys.

- `cmek_operation_unsupported` (HTTP status 400)

  The request is not supported for an organization that uses customer-managed encryption keys.

- `api_key_scope_missing` (HTTP status 403)

  The API key lacks the scope the request needs: `read:claude_tag` for a read, `write:claude_tag` for a change.

- `claude_tag_writes_not_enabled` (HTTP status 403)

  Changes through the Claude Tag API are not enabled for the organization.

- `compliance_configuration_restricted` (HTTP status 403)

  The organization's compliance configuration does not let Claude Tag store anything new.

- `organization_level_scoped_api_key_required` (HTTP status 403)

  The credential is not a scoped API key that is bound at the organization level.

- `remote_sessions_not_enabled` (HTTP status 403)

  Remote sessions are not enabled for the organization.

- `slack_channel_set_up_settings_conflict` (HTTP status 409)

  The request set the channel up, and something else then changed the channel or removed it. Nothing of `settings` was stored.

#### Example

```bash
curl https://api.anthropic.com/v1/organizations/claude_tag/bundles/$BUNDLE_ID \
    -H 'Content-Type: application/json' \
    -H 'anthropic-version: 2026-10-21' \
    -H 'anthropic-beta: experimental-claude-tag-2026-10-21' \
    -H "Authorization: Bearer $ANTHROPIC_API_KEY" \
    -d '{}'
```

##### Response (200)

```json
{
  "id": "id",
  "created_at": "2019-12-27T18:11:19.117Z",
  "description": "description",
  "display_name": "display_name",
  "instructions": "instructions",
  "type": "bundle",
  "updated_at": "2019-12-27T18:11:19.117Z"
}
```

## Claude Tag › Bundles › Plugins

### Get Bundle Plugins

**GET** `/v1/organizations/claude_tag/bundles/{bundle_id}/plugins`

Get the identifiers of the Plugins a Bundle holds.

#### Path parameters

- `bundle_id: string`

  The Bundle's identifier, starting with `capp_`.

#### Headers

- `"anthropic-version": optional string`

  The version of the Claude API you want to use.

  Read more about versioning and our version history [here](https://platform.claude.com/docs/en/api/versioning?sdk=http).

- `"anthropic-beta": optional array of AnthropicBeta`

  This endpoint is in beta: requests must send `experimental-claude-tag-2026-10-21` in this header.

  - `string`

  - `"computer-use-2024-10-22"`

  - `"computer-use-2025-01-24"`

  - `"output-128k-2025-02-19"`

  - `"mcp-client-2025-04-04"`

  - `"mcp-client-2025-11-20"`

  - `"dev-full-thinking-2025-05-14"`

  - `"interleaved-thinking-2025-05-14"`

  - `"code-execution-2025-05-22"`

  - `"context-1m-2025-08-07"`

  - `"context-management-2025-06-27"`

  - `"model-context-window-exceeded-2025-08-26"`

  - `"fast-mode-2026-02-01"`

  - `"output-300k-2026-03-24"`

  - `"user-profiles-2026-03-24"`

  - `"user-profiles-2026-08-18"`

  - `"user-profiles-2026-09-04"`

  - `"advisor-tool-2026-03-01"`

  - `"managed-agents-2026-04-01"`

  - `"dreaming-2026-04-21"`

  - `"thinking-token-count-2026-05-13"`

  - `"server-side-fallback-2026-06-01"`

  - `"server-side-fallback-2026-07-01"`

  - `"fallback-credit-2026-06-01"`

  - `"fallback-credit-2026-07-01"`

  - `"agent-memory-2026-07-22"`

  - `"mid-conversation-tool-changes-2026-07-01"`

  - `"compact-2026-01-12"`

  - `"computer-use-2025-11-24"`

  - `"mcp-tunnels-2026-06-22"`

  - `"structured-outputs-2025-11-13"`

  - `"task-budgets-2026-03-13"`

  - `"thinking-display-updates-2026-08-18"`

  - `"mid-conversation-output-config-2026-07-01"`

  - `"thinking-binding-controls-2026-08-01"`

  - `"mid-conversation-system-clear-at-2026-08-21"`

  - `"compact-2026-09-04"`

  - `"inline-tools-2026-09-15"`

  - `"mcp-client-2026-09-15"`

  - `"ce-plugins-2026-09-01"`

  - `"spend-limit-reads-2026-09-26"`

  - `"telemetry-destinations-2026-08-11"`

  - `"webhooks-2026-10-07"`

  - `"admin-user-sign-out-2026-10-08"`

  - `"message-threads-2026-08-12"`

  - `"analytics-usage-cost-2026-08-24"`

  - `"experimental-claude-tag-2026-10-21"`

  - `"admin-ip-allowlist-2026-10-22"`

  - `"ce-claude-code-managed-settings-2026-10-06"`

  - `"ce-connectors-2026-09-16"`

  - `"ce-project-tags-2026-10-09"`

  - `"efs-2026-10-01"`

  - `"google-managed-data-controls-2026-09-01"`

  - `"mcp-client-2026-11-21"`

  - `"platform-efs-attestation-2026-11-05"`

  - `"resumption-2026-10-08"`

  - `"thinking-display-titles-2026-12-01"`

  - `"user-profiles-billing-2026-10-01"`

#### Returns

- `BetaClaudeTagBundlePlugins object`

  The Plugins a Bundle holds, which load in the sessions that can use the Bundle.

  - `type: "bundle_plugins"`

  - `bundle_id: string`

    The Bundle's identifier. Starts with `capp_`.

  - `plugin_ids: array of string`

    The Plugins' identifiers, in the order the Bundle holds them. Each starts with `plugin_`, except that an entry added in claude.ai can have another form. Empty when it holds none.

#### Errors

Any method can also return the general [HTTP errors](https://platform.claude.com/docs/en/api/errors?sdk=http).

Each code below is the value of `error.details.error_code` in the response body.

- `api_key_scope_missing` (HTTP status 403)

  The API key lacks the scope the request needs: `read:claude_tag` for a read, `write:claude_tag` for a change.

- `claude_tag_writes_not_enabled` (HTTP status 403)

  Changes through the Claude Tag API are not enabled for the organization.

- `compliance_configuration_restricted` (HTTP status 403)

  The organization's compliance configuration does not let Claude Tag store anything new.

- `organization_level_scoped_api_key_required` (HTTP status 403)

  The credential is not a scoped API key that is bound at the organization level.

#### Example

```bash
curl https://api.anthropic.com/v1/organizations/claude_tag/bundles/$BUNDLE_ID/plugins \
    -H 'anthropic-version: 2026-10-21' \
    -H 'anthropic-beta: experimental-claude-tag-2026-10-21' \
    -H "Authorization: Bearer $ANTHROPIC_API_KEY"
```

##### Response (200)

```json
{
  "bundle_id": "capp_011CZkZjLP1cWxj5EtMmdgbq",
  "plugin_ids": [
    "plugin_01JyHfbRkZvD1gW7oTqXc3Ne"
  ],
  "type": "bundle_plugins"
}
```

### Update Bundle Plugins

**POST** `/v1/organizations/claude_tag/bundles/{bundle_id}/plugins`

Replace the Plugins a Bundle holds. `plugin_ids` replaces the whole list, null or an empty list clears it, and leaving it out changes nothing. Each Plugin the update adds must be available to the organization; one the Bundle already holds can always be kept. The later of two updates wins. Some Bundles are managed in claude.ai, and an update of one returns 400.

#### Path parameters

- `bundle_id: string`

  The Bundle's identifier, starting with `capp_`.

#### Headers

- `"anthropic-version": optional string`

  The version of the Claude API you want to use.

  Read more about versioning and our version history [here](https://platform.claude.com/docs/en/api/versioning?sdk=http).

- `"anthropic-beta": optional array of AnthropicBeta`

  This endpoint is in beta: requests must send `experimental-claude-tag-2026-10-21` in this header.

  - `string`

  - `"computer-use-2024-10-22"`

  - `"computer-use-2025-01-24"`

  - `"output-128k-2025-02-19"`

  - `"mcp-client-2025-04-04"`

  - `"mcp-client-2025-11-20"`

  - `"dev-full-thinking-2025-05-14"`

  - `"interleaved-thinking-2025-05-14"`

  - `"code-execution-2025-05-22"`

  - `"context-1m-2025-08-07"`

  - `"context-management-2025-06-27"`

  - `"model-context-window-exceeded-2025-08-26"`

  - `"fast-mode-2026-02-01"`

  - `"output-300k-2026-03-24"`

  - `"user-profiles-2026-03-24"`

  - `"user-profiles-2026-08-18"`

  - `"user-profiles-2026-09-04"`

  - `"advisor-tool-2026-03-01"`

  - `"managed-agents-2026-04-01"`

  - `"dreaming-2026-04-21"`

  - `"thinking-token-count-2026-05-13"`

  - `"server-side-fallback-2026-06-01"`

  - `"server-side-fallback-2026-07-01"`

  - `"fallback-credit-2026-06-01"`

  - `"fallback-credit-2026-07-01"`

  - `"agent-memory-2026-07-22"`

  - `"mid-conversation-tool-changes-2026-07-01"`

  - `"compact-2026-01-12"`

  - `"computer-use-2025-11-24"`

  - `"mcp-tunnels-2026-06-22"`

  - `"structured-outputs-2025-11-13"`

  - `"task-budgets-2026-03-13"`

  - `"thinking-display-updates-2026-08-18"`

  - `"mid-conversation-output-config-2026-07-01"`

  - `"thinking-binding-controls-2026-08-01"`

  - `"mid-conversation-system-clear-at-2026-08-21"`

  - `"compact-2026-09-04"`

  - `"inline-tools-2026-09-15"`

  - `"mcp-client-2026-09-15"`

  - `"ce-plugins-2026-09-01"`

  - `"spend-limit-reads-2026-09-26"`

  - `"telemetry-destinations-2026-08-11"`

  - `"webhooks-2026-10-07"`

  - `"admin-user-sign-out-2026-10-08"`

  - `"message-threads-2026-08-12"`

  - `"analytics-usage-cost-2026-08-24"`

  - `"experimental-claude-tag-2026-10-21"`

  - `"admin-ip-allowlist-2026-10-22"`

  - `"ce-claude-code-managed-settings-2026-10-06"`

  - `"ce-connectors-2026-09-16"`

  - `"ce-project-tags-2026-10-09"`

  - `"efs-2026-10-01"`

  - `"google-managed-data-controls-2026-09-01"`

  - `"mcp-client-2026-11-21"`

  - `"platform-efs-attestation-2026-11-05"`

  - `"resumption-2026-10-08"`

  - `"thinking-display-titles-2026-12-01"`

  - `"user-profiles-billing-2026-10-01"`

#### Body parameters

- `plugin_ids: optional array of string or null`

  The Plugins the Bundle is to hold, which replace the whole list. Each one the update adds is an identifier starting with `plugin_`, and entries the Bundle already holds can be sent back as they are. At most 200 distinct entries when the update adds one. Null or an empty list clears it.

#### Returns

- `BetaClaudeTagBundlePlugins object`

  The Plugins a Bundle holds, which load in the sessions that can use the Bundle.

  - `type: "bundle_plugins"`

  - `bundle_id: string`

    The Bundle's identifier. Starts with `capp_`.

  - `plugin_ids: array of string`

    The Plugins' identifiers, in the order the Bundle holds them. Each starts with `plugin_`, except that an entry added in claude.ai can have another form. Empty when it holds none.

#### Errors

Any method can also return the general [HTTP errors](https://platform.claude.com/docs/en/api/errors?sdk=http).

Each code below is the value of `error.details.error_code` in the response body.

- `bundle_attachment_not_supported` (HTTP status 400)

  The Bundle has an attachment this API does not support editing, so the Bundle can be changed only in claude.ai.

- `bundle_on_call` (HTTP status 400)

  This Bundle is managed in claude.ai and can't be changed through the API.

- `cmek_not_ruled_out` (HTTP status 400)

  The request is not supported for an organization that may use customer-managed encryption keys.

- `cmek_operation_unsupported` (HTTP status 400)

  The request is not supported for an organization that uses customer-managed encryption keys.

- `plugin_limit_exceeded` (HTTP status 400)

  The update adds an entry, and the list would hold more distinct entries than the limit.

- `plugin_not_available` (HTTP status 400)

  The update adds a Plugin that is not available to the organization.

- `api_key_scope_missing` (HTTP status 403)

  The API key lacks the scope the request needs: `read:claude_tag` for a read, `write:claude_tag` for a change.

- `claude_tag_writes_not_enabled` (HTTP status 403)

  Changes through the Claude Tag API are not enabled for the organization.

- `compliance_configuration_restricted` (HTTP status 403)

  The organization's compliance configuration does not let Claude Tag store anything new.

- `organization_level_scoped_api_key_required` (HTTP status 403)

  The credential is not a scoped API key that is bound at the organization level.

- `remote_sessions_not_enabled` (HTTP status 403)

  Remote sessions are not enabled for the organization.

- `slack_channel_set_up_settings_conflict` (HTTP status 409)

  The request set the channel up, and something else then changed the channel or removed it. Nothing of `settings` was stored.

#### Example

```bash
curl https://api.anthropic.com/v1/organizations/claude_tag/bundles/$BUNDLE_ID/plugins \
    -H 'Content-Type: application/json' \
    -H 'anthropic-version: 2026-10-21' \
    -H 'anthropic-beta: experimental-claude-tag-2026-10-21' \
    -H "Authorization: Bearer $ANTHROPIC_API_KEY" \
    -d '{
          "plugin_ids": [
            "plugin_01JyHfbRkZvD1gW7oTqXc3Ne"
          ]
        }'
```

##### Response (200)

```json
{
  "bundle_id": "capp_011CZkZjLP1cWxj5EtMmdgbq",
  "plugin_ids": [
    "plugin_01JyHfbRkZvD1gW7oTqXc3Ne"
  ],
  "type": "bundle_plugins"
}
```

## Claude Tag › Bundles › Repositories

### Get Bundle Repositories

**GET** `/v1/organizations/claude_tag/bundles/{bundle_id}/repositories`

Get the GitHub repositories a Bundle grants Claude write access or read-only access to, by their current names. Access to a personal account's repositories and access that Claude's GitHub App cannot use now are not returned.

#### Path parameters

- `bundle_id: string`

  The Bundle's identifier, starting with `capp_`.

#### Headers

- `"anthropic-version": optional string`

  The version of the Claude API you want to use.

  Read more about versioning and our version history [here](https://platform.claude.com/docs/en/api/versioning?sdk=http).

- `"anthropic-beta": optional array of AnthropicBeta`

  This endpoint is in beta: requests must send `experimental-claude-tag-2026-10-21` in this header.

  - `string`

  - `"computer-use-2024-10-22"`

  - `"computer-use-2025-01-24"`

  - `"output-128k-2025-02-19"`

  - `"mcp-client-2025-04-04"`

  - `"mcp-client-2025-11-20"`

  - `"dev-full-thinking-2025-05-14"`

  - `"interleaved-thinking-2025-05-14"`

  - `"code-execution-2025-05-22"`

  - `"context-1m-2025-08-07"`

  - `"context-management-2025-06-27"`

  - `"model-context-window-exceeded-2025-08-26"`

  - `"fast-mode-2026-02-01"`

  - `"output-300k-2026-03-24"`

  - `"user-profiles-2026-03-24"`

  - `"user-profiles-2026-08-18"`

  - `"user-profiles-2026-09-04"`

  - `"advisor-tool-2026-03-01"`

  - `"managed-agents-2026-04-01"`

  - `"dreaming-2026-04-21"`

  - `"thinking-token-count-2026-05-13"`

  - `"server-side-fallback-2026-06-01"`

  - `"server-side-fallback-2026-07-01"`

  - `"fallback-credit-2026-06-01"`

  - `"fallback-credit-2026-07-01"`

  - `"agent-memory-2026-07-22"`

  - `"mid-conversation-tool-changes-2026-07-01"`

  - `"compact-2026-01-12"`

  - `"computer-use-2025-11-24"`

  - `"mcp-tunnels-2026-06-22"`

  - `"structured-outputs-2025-11-13"`

  - `"task-budgets-2026-03-13"`

  - `"thinking-display-updates-2026-08-18"`

  - `"mid-conversation-output-config-2026-07-01"`

  - `"thinking-binding-controls-2026-08-01"`

  - `"mid-conversation-system-clear-at-2026-08-21"`

  - `"compact-2026-09-04"`

  - `"inline-tools-2026-09-15"`

  - `"mcp-client-2026-09-15"`

  - `"ce-plugins-2026-09-01"`

  - `"spend-limit-reads-2026-09-26"`

  - `"telemetry-destinations-2026-08-11"`

  - `"webhooks-2026-10-07"`

  - `"admin-user-sign-out-2026-10-08"`

  - `"message-threads-2026-08-12"`

  - `"analytics-usage-cost-2026-08-24"`

  - `"experimental-claude-tag-2026-10-21"`

  - `"admin-ip-allowlist-2026-10-22"`

  - `"ce-claude-code-managed-settings-2026-10-06"`

  - `"ce-connectors-2026-09-16"`

  - `"ce-project-tags-2026-10-09"`

  - `"efs-2026-10-01"`

  - `"google-managed-data-controls-2026-09-01"`

  - `"mcp-client-2026-11-21"`

  - `"platform-efs-attestation-2026-11-05"`

  - `"resumption-2026-10-08"`

  - `"thinking-display-titles-2026-12-01"`

  - `"user-profiles-billing-2026-10-01"`

#### Returns

- `BetaClaudeTagBundleRepositories object`

  The GitHub repositories a Bundle grants Claude write access or read-only access to.

  - `type: "bundle_repositories"`

  - `bundle_id: string`

    The Bundle's identifier, starting with `capp_`.

  - `read_only_repositories: array of string`

    The repositories with read-only access, spelled and sorted like `repositories`. A repository with write access is only in `repositories`.

  - `repositories: array of string`

    The repositories with write access. Entries of the form `owner/repo`, or `owner/*` for every repository Claude's GitHub App reaches in that GitHub organization, with `host/` in front on a GitHub Enterprise host. Each is spelled as GitHub spells it now, and the list is sorted by code point after lowercasing.

#### Errors

Any method can also return the general [HTTP errors](https://platform.claude.com/docs/en/api/errors?sdk=http).

Each code below is the value of `error.details.error_code` in the response body.

- `api_key_scope_missing` (HTTP status 403)

  The API key lacks the scope the request needs: `read:claude_tag` for a read, `write:claude_tag` for a change.

- `claude_tag_writes_not_enabled` (HTTP status 403)

  Changes through the Claude Tag API are not enabled for the organization.

- `compliance_configuration_restricted` (HTTP status 403)

  The organization's compliance configuration does not let Claude Tag store anything new.

- `organization_level_scoped_api_key_required` (HTTP status 403)

  The credential is not a scoped API key that is bound at the organization level.

#### Example

```bash
curl https://api.anthropic.com/v1/organizations/claude_tag/bundles/$BUNDLE_ID/repositories \
    -H 'anthropic-version: 2026-10-21' \
    -H 'anthropic-beta: experimental-claude-tag-2026-10-21' \
    -H "Authorization: Bearer $ANTHROPIC_API_KEY"
```

##### Response (200)

```json
{
  "bundle_id": "capp_011CZkZjLP1cWxj5EtMmdgbq",
  "read_only_repositories": [
    "acme/docs"
  ],
  "repositories": [
    "acme/api",
    "acme-labs/*"
  ],
  "type": "bundle_repositories"
}
```

### Update Bundle Repositories

**POST** `/v1/organizations/claude_tag/bundles/{bundle_id}/repositories`

Replace the GitHub repositories a Bundle grants Claude write access or read-only access to. A list left out is unchanged, and null or an empty list clears it. To move a repository from one list to the other, send both lists. An entry the list does not hold must be available to the organization. Access that a read does not return is left as it is, except that adding `owner/*` removes access to a repository that Claude's GitHub App no longer reaches in that GitHub organization. The later of two updates wins. Some Bundles are managed in claude.ai, and an update of one returns 400.

#### Path parameters

- `bundle_id: string`

  The Bundle's identifier, starting with `capp_`.

#### Headers

- `"anthropic-version": optional string`

  The version of the Claude API you want to use.

  Read more about versioning and our version history [here](https://platform.claude.com/docs/en/api/versioning?sdk=http).

- `"anthropic-beta": optional array of AnthropicBeta`

  This endpoint is in beta: requests must send `experimental-claude-tag-2026-10-21` in this header.

  - `string`

  - `"computer-use-2024-10-22"`

  - `"computer-use-2025-01-24"`

  - `"output-128k-2025-02-19"`

  - `"mcp-client-2025-04-04"`

  - `"mcp-client-2025-11-20"`

  - `"dev-full-thinking-2025-05-14"`

  - `"interleaved-thinking-2025-05-14"`

  - `"code-execution-2025-05-22"`

  - `"context-1m-2025-08-07"`

  - `"context-management-2025-06-27"`

  - `"model-context-window-exceeded-2025-08-26"`

  - `"fast-mode-2026-02-01"`

  - `"output-300k-2026-03-24"`

  - `"user-profiles-2026-03-24"`

  - `"user-profiles-2026-08-18"`

  - `"user-profiles-2026-09-04"`

  - `"advisor-tool-2026-03-01"`

  - `"managed-agents-2026-04-01"`

  - `"dreaming-2026-04-21"`

  - `"thinking-token-count-2026-05-13"`

  - `"server-side-fallback-2026-06-01"`

  - `"server-side-fallback-2026-07-01"`

  - `"fallback-credit-2026-06-01"`

  - `"fallback-credit-2026-07-01"`

  - `"agent-memory-2026-07-22"`

  - `"mid-conversation-tool-changes-2026-07-01"`

  - `"compact-2026-01-12"`

  - `"computer-use-2025-11-24"`

  - `"mcp-tunnels-2026-06-22"`

  - `"structured-outputs-2025-11-13"`

  - `"task-budgets-2026-03-13"`

  - `"thinking-display-updates-2026-08-18"`

  - `"mid-conversation-output-config-2026-07-01"`

  - `"thinking-binding-controls-2026-08-01"`

  - `"mid-conversation-system-clear-at-2026-08-21"`

  - `"compact-2026-09-04"`

  - `"inline-tools-2026-09-15"`

  - `"mcp-client-2026-09-15"`

  - `"ce-plugins-2026-09-01"`

  - `"spend-limit-reads-2026-09-26"`

  - `"telemetry-destinations-2026-08-11"`

  - `"webhooks-2026-10-07"`

  - `"admin-user-sign-out-2026-10-08"`

  - `"message-threads-2026-08-12"`

  - `"analytics-usage-cost-2026-08-24"`

  - `"experimental-claude-tag-2026-10-21"`

  - `"admin-ip-allowlist-2026-10-22"`

  - `"ce-claude-code-managed-settings-2026-10-06"`

  - `"ce-connectors-2026-09-16"`

  - `"ce-project-tags-2026-10-09"`

  - `"efs-2026-10-01"`

  - `"google-managed-data-controls-2026-09-01"`

  - `"mcp-client-2026-11-21"`

  - `"platform-efs-attestation-2026-11-05"`

  - `"resumption-2026-10-08"`

  - `"thinking-display-titles-2026-12-01"`

  - `"user-profiles-billing-2026-10-01"`

#### Body parameters

- `read_only_repositories: optional array of string or null`

  The whole list of repositories with read-only access. Each entry the update adds has the form `owner/repo`. Order and letter case are ignored. At most 1,000 distinct entries when the update adds one. Null or an empty list clears it.

- `repositories: optional array of string or null`

  The whole list, in the forms a read returns. Order and letter case are ignored. At most 1,000 distinct entries when the update adds one. Null or an empty list clears it.

#### Returns

- `BetaClaudeTagBundleRepositories object`

  The GitHub repositories a Bundle grants Claude write access or read-only access to.

  - `type: "bundle_repositories"`

  - `bundle_id: string`

    The Bundle's identifier, starting with `capp_`.

  - `read_only_repositories: array of string`

    The repositories with read-only access, spelled and sorted like `repositories`. A repository with write access is only in `repositories`.

  - `repositories: array of string`

    The repositories with write access. Entries of the form `owner/repo`, or `owner/*` for every repository Claude's GitHub App reaches in that GitHub organization, with `host/` in front on a GitHub Enterprise host. Each is spelled as GitHub spells it now, and the list is sorted by code point after lowercasing.

#### Errors

Any method can also return the general [HTTP errors](https://platform.claude.com/docs/en/api/errors?sdk=http).

Each code below is the value of `error.details.error_code` in the response body.

- `bundle_attachment_not_supported` (HTTP status 400)

  The Bundle has an attachment this API does not support editing, so the Bundle can be changed only in claude.ai.

- `bundle_on_call` (HTTP status 400)

  This Bundle is managed in claude.ai and can't be changed through the API.

- `cmek_not_ruled_out` (HTTP status 400)

  The request is not supported for an organization that may use customer-managed encryption keys.

- `cmek_operation_unsupported` (HTTP status 400)

  The request is not supported for an organization that uses customer-managed encryption keys.

- `repository_limit_exceeded` (HTTP status 400)

  The update adds an entry, and the request or the Bundle would hold more than the limit.

- `repository_not_available` (HTTP status 400)

  An added entry names nothing available to the organization.

- `repository_read_only` (HTTP status 400)

  An added entry of `repositories` would raise read-only access that the Bundle grants, and the request leaves `read_only_repositories` out.

- `repository_renamed` (HTTP status 400)

  An added entry is a former name of a repository that is available to the organization.

- `repository_writable` (HTTP status 400)

  An added entry of `read_only_repositories` names a repository that the Bundle grants write access to, and the request leaves `repositories` out.

- `api_key_scope_missing` (HTTP status 403)

  The API key lacks the scope the request needs: `read:claude_tag` for a read, `write:claude_tag` for a change.

- `claude_tag_writes_not_enabled` (HTTP status 403)

  Changes through the Claude Tag API are not enabled for the organization.

- `compliance_configuration_restricted` (HTTP status 403)

  The organization's compliance configuration does not let Claude Tag store anything new.

- `organization_level_scoped_api_key_required` (HTTP status 403)

  The credential is not a scoped API key that is bound at the organization level.

- `remote_sessions_not_enabled` (HTTP status 403)

  Remote sessions are not enabled for the organization.

- `slack_channel_set_up_settings_conflict` (HTTP status 409)

  The request set the channel up, and something else then changed the channel or removed it. Nothing of `settings` was stored.

#### Example

```bash
curl https://api.anthropic.com/v1/organizations/claude_tag/bundles/$BUNDLE_ID/repositories \
    -H 'Content-Type: application/json' \
    -H 'anthropic-version: 2026-10-21' \
    -H 'anthropic-beta: experimental-claude-tag-2026-10-21' \
    -H "Authorization: Bearer $ANTHROPIC_API_KEY" \
    -d '{
          "read_only_repositories": [
            "acme/docs"
          ],
          "repositories": [
            "acme/api",
            "acme-labs/*"
          ]
        }'
```

##### Response (200)

```json
{
  "bundle_id": "capp_011CZkZjLP1cWxj5EtMmdgbq",
  "read_only_repositories": [
    "acme/docs"
  ],
  "repositories": [
    "acme/api",
    "acme-labs/*"
  ],
  "type": "bundle_repositories"
}
```

## Claude Tag › Bundles › Credentials

### List Bundle Credentials

**GET** `/v1/organizations/claude_tag/bundles/{bundle_id}/credentials`

List the credentials a Bundle holds, newest first by `created_at`. No secret is returned.

#### Path parameters

- `bundle_id: string`

  The Bundle's identifier, starting with `capp_`.

#### Query parameters

- `limit: optional number`

  Number of items to return per page, between 1 and 100. Defaults to 20.

  format: int32, maximum: 100

- `page: optional string`

  Opaque cursor from a previous response's `next_page`.

#### Headers

- `"anthropic-version": optional string`

  The version of the Claude API you want to use.

  Read more about versioning and our version history [here](https://platform.claude.com/docs/en/api/versioning?sdk=http).

- `"anthropic-beta": optional array of AnthropicBeta`

  This endpoint is in beta: requests must send `experimental-claude-tag-2026-10-21` in this header.

  - `string`

  - `"computer-use-2024-10-22"`

  - `"computer-use-2025-01-24"`

  - `"output-128k-2025-02-19"`

  - `"mcp-client-2025-04-04"`

  - `"mcp-client-2025-11-20"`

  - `"dev-full-thinking-2025-05-14"`

  - `"interleaved-thinking-2025-05-14"`

  - `"code-execution-2025-05-22"`

  - `"context-1m-2025-08-07"`

  - `"context-management-2025-06-27"`

  - `"model-context-window-exceeded-2025-08-26"`

  - `"fast-mode-2026-02-01"`

  - `"output-300k-2026-03-24"`

  - `"user-profiles-2026-03-24"`

  - `"user-profiles-2026-08-18"`

  - `"user-profiles-2026-09-04"`

  - `"advisor-tool-2026-03-01"`

  - `"managed-agents-2026-04-01"`

  - `"dreaming-2026-04-21"`

  - `"thinking-token-count-2026-05-13"`

  - `"server-side-fallback-2026-06-01"`

  - `"server-side-fallback-2026-07-01"`

  - `"fallback-credit-2026-06-01"`

  - `"fallback-credit-2026-07-01"`

  - `"agent-memory-2026-07-22"`

  - `"mid-conversation-tool-changes-2026-07-01"`

  - `"compact-2026-01-12"`

  - `"computer-use-2025-11-24"`

  - `"mcp-tunnels-2026-06-22"`

  - `"structured-outputs-2025-11-13"`

  - `"task-budgets-2026-03-13"`

  - `"thinking-display-updates-2026-08-18"`

  - `"mid-conversation-output-config-2026-07-01"`

  - `"thinking-binding-controls-2026-08-01"`

  - `"mid-conversation-system-clear-at-2026-08-21"`

  - `"compact-2026-09-04"`

  - `"inline-tools-2026-09-15"`

  - `"mcp-client-2026-09-15"`

  - `"ce-plugins-2026-09-01"`

  - `"spend-limit-reads-2026-09-26"`

  - `"telemetry-destinations-2026-08-11"`

  - `"webhooks-2026-10-07"`

  - `"admin-user-sign-out-2026-10-08"`

  - `"message-threads-2026-08-12"`

  - `"analytics-usage-cost-2026-08-24"`

  - `"experimental-claude-tag-2026-10-21"`

  - `"admin-ip-allowlist-2026-10-22"`

  - `"ce-claude-code-managed-settings-2026-10-06"`

  - `"ce-connectors-2026-09-16"`

  - `"ce-project-tags-2026-10-09"`

  - `"efs-2026-10-01"`

  - `"google-managed-data-controls-2026-09-01"`

  - `"mcp-client-2026-11-21"`

  - `"platform-efs-attestation-2026-11-05"`

  - `"resumption-2026-10-08"`

  - `"thinking-display-titles-2026-12-01"`

  - `"user-profiles-billing-2026-10-01"`

#### Returns

- `data: array of BetaClaudeTagBundleCredential`

  Credentials on this page, newest first.

  - `type: "bundle_credential"`

  - `id: string`

    The credential's identifier. Starts with `apc_`.

  - `allowed_hosts: array of string`

    The hosts the credential is sent to. An entry is a hostname, or `*.` followed by a domain, which covers the hosts under that domain and not the domain itself. Never empty.

  - `auth: BetaClaudeTagBundleCredentialAuth`

    How the credential authenticates.

    - `BetaClaudeTagBundleCredentialBearerAuth object`

      The credential sends fixed headers.

      - `type: "bearer"`

      - `headers: array of BetaClaudeTagBundleCredentialHeader`

        The headers it sends. Their values are never returned.

        - `name: string`

          The header's name.

    - `BetaClaudeTagBundleCredentialBasicAuth object`

      The credential sends a username and password by HTTP Basic authentication. Neither is returned.

      - `type: "basic"`

    - `BetaClaudeTagBundleCredentialAnthropicOIDCAuth object`

      A credential of the type `anthropic_oidc`, which is managed in claude.ai.

      - `type: "anthropic_oidc"`

    - `BetaClaudeTagBundleCredentialAWSSigV4Auth object`

      A credential of the type `aws_sigv4`, which is managed in claude.ai.

      - `type: "aws_sigv4"`

    - `BetaClaudeTagBundleCredentialBodyParamAuth object`

      A credential of the type `body_param`, which is managed in claude.ai.

      - `type: "body_param"`

    - `BetaClaudeTagBundleCredentialGCPServiceAccountKeyAuth object`

      An access token that Claude Tag gets with a Google Cloud service-account key.

      - `type: "gcp_service_account_key"`

      - `scope: string`

        The scope of its access tokens.

      - `subject: string or null`

        The email address of the Google Workspace user it acts as. Null when it acts as the service account.

    - `BetaClaudeTagBundleCredentialMCPOAuthAuth object`

      A credential of the type `mcp_oauth`, which is managed in claude.ai.

      - `type: "mcp_oauth"`

    - `BetaClaudeTagBundleCredentialOAuth2AuthorizationCodeAuth object`

      A credential of the type `oauth2_authorization_code`, which is managed in claude.ai.

      - `type: "oauth2_authorization_code"`

    - `BetaClaudeTagBundleCredentialOAuth2ClientCredentialsAuth object`

      A credential of the type `oauth2_client_credentials`, which is managed in claude.ai.

      - `type: "oauth2_client_credentials"`

    - `BetaClaudeTagBundleCredentialOAuth2JWTBearerAuth object`

      An access token that Claude Tag gets with a signed JWT (RFC 7523).

      - `type: "oauth2_jwt_bearer"`

      - `audience: string`

        The JWT's `aud` claim.

      - `issuer: string`

        The JWT's `iss` claim.

      - `jwt_lifetime_seconds: number`

        How many seconds each JWT is valid.

        format: int32

      - `scope: string or null`

        The JWT's `scope` claim. Null when it has none.

      - `subject: string or null`

        The JWT's `sub` claim. Null when it has none.

      - `token_endpoint: string`

        The URL that exchanges the JWT for an access token.

    - `BetaClaudeTagBundleCredentialGCPIAPAuth object`

      A credential of the type `gcp_iap`, which is managed in claude.ai.

      - `type: "gcp_iap"`

  - `bundle_id: string`

    The Bundle's identifier. Starts with `capp_`.

  - `created_at: string`

    Time the credential was created.

    format: date-time

  - `display_name: string`

    The credential's name. Always set.

  - `last_used_at: string or null`

    Time the credential was last sent. Null when it never was. It can trail the last use.

    format: date-time

  - `path_prefixes: array of string or null`

    The starts of the paths the credential is sent to. Empty when every path is allowed. Null when `read_only` is true.

  - `read_only: boolean`

    True when this API cannot update or delete the credential. A person changes it in claude.ai.

  - `updated_at: string`

    Time of the last change to the credential.

    format: date-time

- `next_page: string or null`

  Cursor for the next page. Null on the last page.

#### Errors

Any method can also return the general [HTTP errors](https://platform.claude.com/docs/en/api/errors?sdk=http).

Each code below is the value of `error.details.error_code` in the response body.

- `api_key_scope_missing` (HTTP status 403)

  The API key lacks the scope the request needs: `read:claude_tag` for a read, `write:claude_tag` for a change.

- `claude_tag_writes_not_enabled` (HTTP status 403)

  Changes through the Claude Tag API are not enabled for the organization.

- `compliance_configuration_restricted` (HTTP status 403)

  The organization's compliance configuration does not let Claude Tag store anything new.

- `organization_level_scoped_api_key_required` (HTTP status 403)

  The credential is not a scoped API key that is bound at the organization level.

#### Example

```bash
curl https://api.anthropic.com/v1/organizations/claude_tag/bundles/$BUNDLE_ID/credentials \
    -H 'anthropic-version: 2026-10-21' \
    -H 'anthropic-beta: experimental-claude-tag-2026-10-21' \
    -H "Authorization: Bearer $ANTHROPIC_API_KEY"
```

##### Response (200)

```json
{
  "data": [
    {
      "id": "apc_01SvpyRQK3nN6eH9uhRA7n1q",
      "allowed_hosts": [
        "api.example.com"
      ],
      "auth": {
        "headers": [
          {
            "name": "Authorization"
          }
        ],
        "type": "bearer"
      },
      "bundle_id": "capp_011CZkZjLP1cWxj5EtMmdgbq",
      "created_at": "2026-12-09T18:00:00Z",
      "display_name": "Internal billing API",
      "last_used_at": null,
      "path_prefixes": [
        "/api/v1/"
      ],
      "read_only": false,
      "type": "bundle_credential",
      "updated_at": "2026-12-09T18:00:00Z"
    }
  ],
  "next_page": "next_page"
}
```

### Create Bundle Credential

**POST** `/v1/organizations/claude_tag/bundles/{bundle_id}/credentials`

Add a credential to a Bundle. Sessions that use the Bundle can then reach the credential's hosts and paths with any HTTP method. Claude Tag adds the credential to those requests. In an Anthropic-hosted environment, this does not apply to Claude's fetch tool or to API requests and Git operations on GitHub. The secret is not tried against the service, and no response returns it. The request can be sent again after a timeout or a 5xx: it returns 409 if the credential was stored.

#### Path parameters

- `bundle_id: string`

  The Bundle's identifier, starting with `capp_`.

#### Headers

- `"anthropic-version": optional string`

  The version of the Claude API you want to use.

  Read more about versioning and our version history [here](https://platform.claude.com/docs/en/api/versioning?sdk=http).

- `"anthropic-beta": optional array of AnthropicBeta`

  This endpoint is in beta: requests must send `experimental-claude-tag-2026-10-21` in this header.

  - `string`

  - `"computer-use-2024-10-22"`

  - `"computer-use-2025-01-24"`

  - `"output-128k-2025-02-19"`

  - `"mcp-client-2025-04-04"`

  - `"mcp-client-2025-11-20"`

  - `"dev-full-thinking-2025-05-14"`

  - `"interleaved-thinking-2025-05-14"`

  - `"code-execution-2025-05-22"`

  - `"context-1m-2025-08-07"`

  - `"context-management-2025-06-27"`

  - `"model-context-window-exceeded-2025-08-26"`

  - `"fast-mode-2026-02-01"`

  - `"output-300k-2026-03-24"`

  - `"user-profiles-2026-03-24"`

  - `"user-profiles-2026-08-18"`

  - `"user-profiles-2026-09-04"`

  - `"advisor-tool-2026-03-01"`

  - `"managed-agents-2026-04-01"`

  - `"dreaming-2026-04-21"`

  - `"thinking-token-count-2026-05-13"`

  - `"server-side-fallback-2026-06-01"`

  - `"server-side-fallback-2026-07-01"`

  - `"fallback-credit-2026-06-01"`

  - `"fallback-credit-2026-07-01"`

  - `"agent-memory-2026-07-22"`

  - `"mid-conversation-tool-changes-2026-07-01"`

  - `"compact-2026-01-12"`

  - `"computer-use-2025-11-24"`

  - `"mcp-tunnels-2026-06-22"`

  - `"structured-outputs-2025-11-13"`

  - `"task-budgets-2026-03-13"`

  - `"thinking-display-updates-2026-08-18"`

  - `"mid-conversation-output-config-2026-07-01"`

  - `"thinking-binding-controls-2026-08-01"`

  - `"mid-conversation-system-clear-at-2026-08-21"`

  - `"compact-2026-09-04"`

  - `"inline-tools-2026-09-15"`

  - `"mcp-client-2026-09-15"`

  - `"ce-plugins-2026-09-01"`

  - `"spend-limit-reads-2026-09-26"`

  - `"telemetry-destinations-2026-08-11"`

  - `"webhooks-2026-10-07"`

  - `"admin-user-sign-out-2026-10-08"`

  - `"message-threads-2026-08-12"`

  - `"analytics-usage-cost-2026-08-24"`

  - `"experimental-claude-tag-2026-10-21"`

  - `"admin-ip-allowlist-2026-10-22"`

  - `"ce-claude-code-managed-settings-2026-10-06"`

  - `"ce-connectors-2026-09-16"`

  - `"ce-project-tags-2026-10-09"`

  - `"efs-2026-10-01"`

  - `"google-managed-data-controls-2026-09-01"`

  - `"mcp-client-2026-11-21"`

  - `"platform-efs-attestation-2026-11-05"`

  - `"resumption-2026-10-08"`

  - `"thinking-display-titles-2026-12-01"`

  - `"user-profiles-billing-2026-10-01"`

#### Body parameters

- `allowed_hosts: array of string`

  The hosts to send the credential to. 1 to 100 entries. An entry is a hostname, or `*.` followed by a domain.

- `auth: BetaClaudeTagBundleCredentialAuthParam`

  How the credential authenticates.

  - `BetaClaudeTagBundleCredentialBearerAuthParam object`

    Send fixed headers. Each replaces a header of the same name that the session sent.

    - `type: "bearer"`

    - `headers: array of BetaClaudeTagBundleCredentialHeaderParam`

      The headers to send, 1 to 16.

      - `name: string`

        An HTTP header name, up to 128 bytes.

      - `value: string`

        The header's whole value, with any scheme, as in `Bearer sk_...`. Up to 8,192 bytes. Never returned.

  - `BetaClaudeTagBundleCredentialBasicAuthParam object`

    Send a username and password by HTTP Basic authentication.

    - `type: "basic"`

    - `password: string`

      The password, up to 8,192 bytes. It can be empty. Never returned.

    - `username: string`

      The username, 1 to 512 bytes. Never returned.

  - `BetaClaudeTagBundleCredentialGCPServiceAccountKeyAuthParam object`

    Send an access token that Claude Tag gets with a Google Cloud service-account key.

    - `type: "gcp_service_account_key"`

    - `key: string`

      The JSON key file of a Google Cloud service account. Never returned.

    - `scope: string`

      One or more OAuth scopes, separated by spaces.

    - `subject: optional string or null`

      The email address of the Google Workspace user to act as. Null acts as the service account.

  - `BetaClaudeTagBundleCredentialOAuth2JWTBearerAuthParam object`

    Send an access token that Claude Tag gets with a signed JWT (RFC 7523).

    - `type: "oauth2_jwt_bearer"`

    - `audience: string`

      The JWT's `aud` claim.

    - `issuer: string`

      The JWT's `iss` claim.

    - `private_key: string`

      An unencrypted RSA private key in PEM format. Never returned.

    - `token_endpoint: string`

      The HTTPS URL that exchanges the JWT for an access token.

    - `jwt_lifetime_seconds: optional number or null`

      How many seconds each JWT is valid, 1 to 3,600. Defaults to 300.

      format: int32

    - `scope: optional string or null`

      The JWT's `scope` claim. Null sends none.

    - `subject: optional string or null`

      The JWT's `sub` claim. Null sends none.

- `display_name: string`

  A single-line name, up to 255 characters.

- `path_prefixes: optional array of string or null`

  The starts of the paths to send the credential to. Up to 8 entries of up to 128 bytes, each starting with `/`. Null or an empty list allows every path.

#### Returns

- `BetaClaudeTagBundleCredential object`

  A secret a Bundle holds for an outside service. Claude Tag adds it to the requests that a session sends to that service, and does not give it to the session.

  - `type: "bundle_credential"`

  - `id: string`

    The credential's identifier. Starts with `apc_`.

  - `allowed_hosts: array of string`

    The hosts the credential is sent to. An entry is a hostname, or `*.` followed by a domain, which covers the hosts under that domain and not the domain itself. Never empty.

  - `auth: BetaClaudeTagBundleCredentialAuth`

    How the credential authenticates.

    - `BetaClaudeTagBundleCredentialBearerAuth object`

      The credential sends fixed headers.

      - `type: "bearer"`

      - `headers: array of BetaClaudeTagBundleCredentialHeader`

        The headers it sends. Their values are never returned.

        - `name: string`

          The header's name.

    - `BetaClaudeTagBundleCredentialBasicAuth object`

      The credential sends a username and password by HTTP Basic authentication. Neither is returned.

      - `type: "basic"`

    - `BetaClaudeTagBundleCredentialAnthropicOIDCAuth object`

      A credential of the type `anthropic_oidc`, which is managed in claude.ai.

      - `type: "anthropic_oidc"`

    - `BetaClaudeTagBundleCredentialAWSSigV4Auth object`

      A credential of the type `aws_sigv4`, which is managed in claude.ai.

      - `type: "aws_sigv4"`

    - `BetaClaudeTagBundleCredentialBodyParamAuth object`

      A credential of the type `body_param`, which is managed in claude.ai.

      - `type: "body_param"`

    - `BetaClaudeTagBundleCredentialGCPServiceAccountKeyAuth object`

      An access token that Claude Tag gets with a Google Cloud service-account key.

      - `type: "gcp_service_account_key"`

      - `scope: string`

        The scope of its access tokens.

      - `subject: string or null`

        The email address of the Google Workspace user it acts as. Null when it acts as the service account.

    - `BetaClaudeTagBundleCredentialMCPOAuthAuth object`

      A credential of the type `mcp_oauth`, which is managed in claude.ai.

      - `type: "mcp_oauth"`

    - `BetaClaudeTagBundleCredentialOAuth2AuthorizationCodeAuth object`

      A credential of the type `oauth2_authorization_code`, which is managed in claude.ai.

      - `type: "oauth2_authorization_code"`

    - `BetaClaudeTagBundleCredentialOAuth2ClientCredentialsAuth object`

      A credential of the type `oauth2_client_credentials`, which is managed in claude.ai.

      - `type: "oauth2_client_credentials"`

    - `BetaClaudeTagBundleCredentialOAuth2JWTBearerAuth object`

      An access token that Claude Tag gets with a signed JWT (RFC 7523).

      - `type: "oauth2_jwt_bearer"`

      - `audience: string`

        The JWT's `aud` claim.

      - `issuer: string`

        The JWT's `iss` claim.

      - `jwt_lifetime_seconds: number`

        How many seconds each JWT is valid.

        format: int32

      - `scope: string or null`

        The JWT's `scope` claim. Null when it has none.

      - `subject: string or null`

        The JWT's `sub` claim. Null when it has none.

      - `token_endpoint: string`

        The URL that exchanges the JWT for an access token.

    - `BetaClaudeTagBundleCredentialGCPIAPAuth object`

      A credential of the type `gcp_iap`, which is managed in claude.ai.

      - `type: "gcp_iap"`

  - `bundle_id: string`

    The Bundle's identifier. Starts with `capp_`.

  - `created_at: string`

    Time the credential was created.

    format: date-time

  - `display_name: string`

    The credential's name. Always set.

  - `last_used_at: string or null`

    Time the credential was last sent. Null when it never was. It can trail the last use.

    format: date-time

  - `path_prefixes: array of string or null`

    The starts of the paths the credential is sent to. Empty when every path is allowed. Null when `read_only` is true.

  - `read_only: boolean`

    True when this API cannot update or delete the credential. A person changes it in claude.ai.

  - `updated_at: string`

    Time of the last change to the credential.

    format: date-time

#### Errors

Any method can also return the general [HTTP errors](https://platform.claude.com/docs/en/api/errors?sdk=http).

Each code below is the value of `error.details.error_code` in the response body.

- `bundle_attachment_not_supported` (HTTP status 400)

  The Bundle has an attachment this API does not support editing, so the Bundle can be changed only in claude.ai.

- `bundle_on_call` (HTTP status 400)

  This Bundle is managed in claude.ai and can't be changed through the API.

- `cmek_not_ruled_out` (HTTP status 400)

  The request is not supported for an organization that may use customer-managed encryption keys.

- `cmek_operation_unsupported` (HTTP status 400)

  The request is not supported for an organization that uses customer-managed encryption keys.

- `credential_auth_required` (HTTP status 400)

  The update lets the credential match a request that it did not match before, or changes a setting in `auth`, and leaves the secret out.

- `credential_host_not_allowed` (HTTP status 400)

  The request includes a host that no credential may reach.

- `credential_host_restricted` (HTTP status 400)

  The organization has a network rule that blocks requests to a host in the request or requires approval for them.

- `credential_limit_exceeded` (HTTP status 400)

  The Bundle holds as many credentials as it can. Only a create returns this.

- `api_key_scope_missing` (HTTP status 403)

  The API key lacks the scope the request needs: `read:claude_tag` for a read, `write:claude_tag` for a change.

- `claude_tag_writes_not_enabled` (HTTP status 403)

  Changes through the Claude Tag API are not enabled for the organization.

- `compliance_configuration_restricted` (HTTP status 403)

  The organization's compliance configuration does not let Claude Tag store anything new.

- `organization_level_scoped_api_key_required` (HTTP status 403)

  The credential is not a scoped API key that is bound at the organization level.

- `remote_sessions_not_enabled` (HTTP status 403)

  Remote sessions are not enabled for the organization.

- `credential_already_exists` (HTTP status 409)

  Another credential of the Bundle has the same `allowed_hosts` and `path_prefixes`.

- `credential_host_in_use` (HTTP status 409)

  `allowed_hosts` covers a host that a read-only credential of the Bundle also covers.

#### Example

```bash
curl https://api.anthropic.com/v1/organizations/claude_tag/bundles/$BUNDLE_ID/credentials \
    -H 'Content-Type: application/json' \
    -H 'anthropic-version: 2026-10-21' \
    -H 'anthropic-beta: experimental-claude-tag-2026-10-21' \
    -H "Authorization: Bearer $ANTHROPIC_API_KEY" \
    -d '{
          "allowed_hosts": [
            "api.example.com"
          ],
          "auth": {
            "headers": [
              {
                "name": "Authorization",
                "value": "Bearer YOUR_TOKEN"
              }
            ],
            "type": "bearer"
          },
          "display_name": "Internal billing API"
        }'
```

##### Response (200)

```json
{
  "id": "apc_01SvpyRQK3nN6eH9uhRA7n1q",
  "allowed_hosts": [
    "api.example.com"
  ],
  "auth": {
    "headers": [
      {
        "name": "Authorization"
      }
    ],
    "type": "bearer"
  },
  "bundle_id": "capp_011CZkZjLP1cWxj5EtMmdgbq",
  "created_at": "2026-12-09T18:00:00Z",
  "display_name": "Internal billing API",
  "last_used_at": null,
  "path_prefixes": [
    "/api/v1/"
  ],
  "read_only": false,
  "type": "bundle_credential",
  "updated_at": "2026-12-09T18:00:00Z"
}
```

### Get Bundle Credential

**GET** `/v1/organizations/claude_tag/bundles/{bundle_id}/credentials/{credential_id}`

Get one credential of a Bundle. No secret is returned.

#### Path parameters

- `bundle_id: string`

  The Bundle's identifier, starting with `capp_`.

- `credential_id: string`

  The credential's identifier, starting with `apc_`.

#### Headers

- `"anthropic-version": optional string`

  The version of the Claude API you want to use.

  Read more about versioning and our version history [here](https://platform.claude.com/docs/en/api/versioning?sdk=http).

- `"anthropic-beta": optional array of AnthropicBeta`

  This endpoint is in beta: requests must send `experimental-claude-tag-2026-10-21` in this header.

  - `string`

  - `"computer-use-2024-10-22"`

  - `"computer-use-2025-01-24"`

  - `"output-128k-2025-02-19"`

  - `"mcp-client-2025-04-04"`

  - `"mcp-client-2025-11-20"`

  - `"dev-full-thinking-2025-05-14"`

  - `"interleaved-thinking-2025-05-14"`

  - `"code-execution-2025-05-22"`

  - `"context-1m-2025-08-07"`

  - `"context-management-2025-06-27"`

  - `"model-context-window-exceeded-2025-08-26"`

  - `"fast-mode-2026-02-01"`

  - `"output-300k-2026-03-24"`

  - `"user-profiles-2026-03-24"`

  - `"user-profiles-2026-08-18"`

  - `"user-profiles-2026-09-04"`

  - `"advisor-tool-2026-03-01"`

  - `"managed-agents-2026-04-01"`

  - `"dreaming-2026-04-21"`

  - `"thinking-token-count-2026-05-13"`

  - `"server-side-fallback-2026-06-01"`

  - `"server-side-fallback-2026-07-01"`

  - `"fallback-credit-2026-06-01"`

  - `"fallback-credit-2026-07-01"`

  - `"agent-memory-2026-07-22"`

  - `"mid-conversation-tool-changes-2026-07-01"`

  - `"compact-2026-01-12"`

  - `"computer-use-2025-11-24"`

  - `"mcp-tunnels-2026-06-22"`

  - `"structured-outputs-2025-11-13"`

  - `"task-budgets-2026-03-13"`

  - `"thinking-display-updates-2026-08-18"`

  - `"mid-conversation-output-config-2026-07-01"`

  - `"thinking-binding-controls-2026-08-01"`

  - `"mid-conversation-system-clear-at-2026-08-21"`

  - `"compact-2026-09-04"`

  - `"inline-tools-2026-09-15"`

  - `"mcp-client-2026-09-15"`

  - `"ce-plugins-2026-09-01"`

  - `"spend-limit-reads-2026-09-26"`

  - `"telemetry-destinations-2026-08-11"`

  - `"webhooks-2026-10-07"`

  - `"admin-user-sign-out-2026-10-08"`

  - `"message-threads-2026-08-12"`

  - `"analytics-usage-cost-2026-08-24"`

  - `"experimental-claude-tag-2026-10-21"`

  - `"admin-ip-allowlist-2026-10-22"`

  - `"ce-claude-code-managed-settings-2026-10-06"`

  - `"ce-connectors-2026-09-16"`

  - `"ce-project-tags-2026-10-09"`

  - `"efs-2026-10-01"`

  - `"google-managed-data-controls-2026-09-01"`

  - `"mcp-client-2026-11-21"`

  - `"platform-efs-attestation-2026-11-05"`

  - `"resumption-2026-10-08"`

  - `"thinking-display-titles-2026-12-01"`

  - `"user-profiles-billing-2026-10-01"`

#### Returns

- `BetaClaudeTagBundleCredential object`

  A secret a Bundle holds for an outside service. Claude Tag adds it to the requests that a session sends to that service, and does not give it to the session.

  - `type: "bundle_credential"`

  - `id: string`

    The credential's identifier. Starts with `apc_`.

  - `allowed_hosts: array of string`

    The hosts the credential is sent to. An entry is a hostname, or `*.` followed by a domain, which covers the hosts under that domain and not the domain itself. Never empty.

  - `auth: BetaClaudeTagBundleCredentialAuth`

    How the credential authenticates.

    - `BetaClaudeTagBundleCredentialBearerAuth object`

      The credential sends fixed headers.

      - `type: "bearer"`

      - `headers: array of BetaClaudeTagBundleCredentialHeader`

        The headers it sends. Their values are never returned.

        - `name: string`

          The header's name.

    - `BetaClaudeTagBundleCredentialBasicAuth object`

      The credential sends a username and password by HTTP Basic authentication. Neither is returned.

      - `type: "basic"`

    - `BetaClaudeTagBundleCredentialAnthropicOIDCAuth object`

      A credential of the type `anthropic_oidc`, which is managed in claude.ai.

      - `type: "anthropic_oidc"`

    - `BetaClaudeTagBundleCredentialAWSSigV4Auth object`

      A credential of the type `aws_sigv4`, which is managed in claude.ai.

      - `type: "aws_sigv4"`

    - `BetaClaudeTagBundleCredentialBodyParamAuth object`

      A credential of the type `body_param`, which is managed in claude.ai.

      - `type: "body_param"`

    - `BetaClaudeTagBundleCredentialGCPServiceAccountKeyAuth object`

      An access token that Claude Tag gets with a Google Cloud service-account key.

      - `type: "gcp_service_account_key"`

      - `scope: string`

        The scope of its access tokens.

      - `subject: string or null`

        The email address of the Google Workspace user it acts as. Null when it acts as the service account.

    - `BetaClaudeTagBundleCredentialMCPOAuthAuth object`

      A credential of the type `mcp_oauth`, which is managed in claude.ai.

      - `type: "mcp_oauth"`

    - `BetaClaudeTagBundleCredentialOAuth2AuthorizationCodeAuth object`

      A credential of the type `oauth2_authorization_code`, which is managed in claude.ai.

      - `type: "oauth2_authorization_code"`

    - `BetaClaudeTagBundleCredentialOAuth2ClientCredentialsAuth object`

      A credential of the type `oauth2_client_credentials`, which is managed in claude.ai.

      - `type: "oauth2_client_credentials"`

    - `BetaClaudeTagBundleCredentialOAuth2JWTBearerAuth object`

      An access token that Claude Tag gets with a signed JWT (RFC 7523).

      - `type: "oauth2_jwt_bearer"`

      - `audience: string`

        The JWT's `aud` claim.

      - `issuer: string`

        The JWT's `iss` claim.

      - `jwt_lifetime_seconds: number`

        How many seconds each JWT is valid.

        format: int32

      - `scope: string or null`

        The JWT's `scope` claim. Null when it has none.

      - `subject: string or null`

        The JWT's `sub` claim. Null when it has none.

      - `token_endpoint: string`

        The URL that exchanges the JWT for an access token.

    - `BetaClaudeTagBundleCredentialGCPIAPAuth object`

      A credential of the type `gcp_iap`, which is managed in claude.ai.

      - `type: "gcp_iap"`

  - `bundle_id: string`

    The Bundle's identifier. Starts with `capp_`.

  - `created_at: string`

    Time the credential was created.

    format: date-time

  - `display_name: string`

    The credential's name. Always set.

  - `last_used_at: string or null`

    Time the credential was last sent. Null when it never was. It can trail the last use.

    format: date-time

  - `path_prefixes: array of string or null`

    The starts of the paths the credential is sent to. Empty when every path is allowed. Null when `read_only` is true.

  - `read_only: boolean`

    True when this API cannot update or delete the credential. A person changes it in claude.ai.

  - `updated_at: string`

    Time of the last change to the credential.

    format: date-time

#### Errors

Any method can also return the general [HTTP errors](https://platform.claude.com/docs/en/api/errors?sdk=http).

Each code below is the value of `error.details.error_code` in the response body.

- `api_key_scope_missing` (HTTP status 403)

  The API key lacks the scope the request needs: `read:claude_tag` for a read, `write:claude_tag` for a change.

- `claude_tag_writes_not_enabled` (HTTP status 403)

  Changes through the Claude Tag API are not enabled for the organization.

- `compliance_configuration_restricted` (HTTP status 403)

  The organization's compliance configuration does not let Claude Tag store anything new.

- `organization_level_scoped_api_key_required` (HTTP status 403)

  The credential is not a scoped API key that is bound at the organization level.

#### Example

```bash
curl https://api.anthropic.com/v1/organizations/claude_tag/bundles/$BUNDLE_ID/credentials/$CREDENTIAL_ID \
    -H 'anthropic-version: 2026-10-21' \
    -H 'anthropic-beta: experimental-claude-tag-2026-10-21' \
    -H "Authorization: Bearer $ANTHROPIC_API_KEY"
```

##### Response (200)

```json
{
  "id": "apc_01SvpyRQK3nN6eH9uhRA7n1q",
  "allowed_hosts": [
    "api.example.com"
  ],
  "auth": {
    "headers": [
      {
        "name": "Authorization"
      }
    ],
    "type": "bearer"
  },
  "bundle_id": "capp_011CZkZjLP1cWxj5EtMmdgbq",
  "created_at": "2026-12-09T18:00:00Z",
  "display_name": "Internal billing API",
  "last_used_at": null,
  "path_prefixes": [
    "/api/v1/"
  ],
  "read_only": false,
  "type": "bundle_credential",
  "updated_at": "2026-12-09T18:00:00Z"
}
```

### Update Bundle Credential

**POST** `/v1/organizations/claude_tag/bundles/{bundle_id}/credentials/{credential_id}`

Change a credential of a Bundle. It keeps its identifier. If any field is refused, no field is stored. A field left out is unchanged. You must include the secret if the update lets the credential match requests that it did not match before or changes a setting in `auth`. A credential whose `read_only` is true is changed in claude.ai.

#### Path parameters

- `bundle_id: string`

  The Bundle's identifier, starting with `capp_`.

- `credential_id: string`

  The credential's identifier, starting with `apc_`.

#### Headers

- `"anthropic-version": optional string`

  The version of the Claude API you want to use.

  Read more about versioning and our version history [here](https://platform.claude.com/docs/en/api/versioning?sdk=http).

- `"anthropic-beta": optional array of AnthropicBeta`

  This endpoint is in beta: requests must send `experimental-claude-tag-2026-10-21` in this header.

  - `string`

  - `"computer-use-2024-10-22"`

  - `"computer-use-2025-01-24"`

  - `"output-128k-2025-02-19"`

  - `"mcp-client-2025-04-04"`

  - `"mcp-client-2025-11-20"`

  - `"dev-full-thinking-2025-05-14"`

  - `"interleaved-thinking-2025-05-14"`

  - `"code-execution-2025-05-22"`

  - `"context-1m-2025-08-07"`

  - `"context-management-2025-06-27"`

  - `"model-context-window-exceeded-2025-08-26"`

  - `"fast-mode-2026-02-01"`

  - `"output-300k-2026-03-24"`

  - `"user-profiles-2026-03-24"`

  - `"user-profiles-2026-08-18"`

  - `"user-profiles-2026-09-04"`

  - `"advisor-tool-2026-03-01"`

  - `"managed-agents-2026-04-01"`

  - `"dreaming-2026-04-21"`

  - `"thinking-token-count-2026-05-13"`

  - `"server-side-fallback-2026-06-01"`

  - `"server-side-fallback-2026-07-01"`

  - `"fallback-credit-2026-06-01"`

  - `"fallback-credit-2026-07-01"`

  - `"agent-memory-2026-07-22"`

  - `"mid-conversation-tool-changes-2026-07-01"`

  - `"compact-2026-01-12"`

  - `"computer-use-2025-11-24"`

  - `"mcp-tunnels-2026-06-22"`

  - `"structured-outputs-2025-11-13"`

  - `"task-budgets-2026-03-13"`

  - `"thinking-display-updates-2026-08-18"`

  - `"mid-conversation-output-config-2026-07-01"`

  - `"thinking-binding-controls-2026-08-01"`

  - `"mid-conversation-system-clear-at-2026-08-21"`

  - `"compact-2026-09-04"`

  - `"inline-tools-2026-09-15"`

  - `"mcp-client-2026-09-15"`

  - `"ce-plugins-2026-09-01"`

  - `"spend-limit-reads-2026-09-26"`

  - `"telemetry-destinations-2026-08-11"`

  - `"webhooks-2026-10-07"`

  - `"admin-user-sign-out-2026-10-08"`

  - `"message-threads-2026-08-12"`

  - `"analytics-usage-cost-2026-08-24"`

  - `"experimental-claude-tag-2026-10-21"`

  - `"admin-ip-allowlist-2026-10-22"`

  - `"ce-claude-code-managed-settings-2026-10-06"`

  - `"ce-connectors-2026-09-16"`

  - `"ce-project-tags-2026-10-09"`

  - `"efs-2026-10-01"`

  - `"google-managed-data-controls-2026-09-01"`

  - `"mcp-client-2026-11-21"`

  - `"platform-efs-attestation-2026-11-05"`

  - `"resumption-2026-10-08"`

  - `"thinking-display-titles-2026-12-01"`

  - `"user-profiles-billing-2026-10-01"`

#### Body parameters

- `allowed_hosts: optional array of string`

  The hosts to send the credential to, as the whole list. 1 to 100 entries. An entry is a hostname, or `*.` followed by a domain.

- `auth: optional BetaClaudeTagBundleCredentialAuthUpdate`

  How the credential authenticates. Its `type` must match the credential's. For `bearer` and `basic`, it replaces the whole object. For `gcp_service_account_key` and `oauth2_jwt_bearer`, a field left out is unchanged.

  - `BetaClaudeTagBundleCredentialBearerAuthParam object`

    Send fixed headers. Each replaces a header of the same name that the session sent.

    - `type: "bearer"`

    - `headers: array of BetaClaudeTagBundleCredentialHeaderParam`

      The headers to send, 1 to 16.

      - `name: string`

        An HTTP header name, up to 128 bytes.

      - `value: string`

        The header's whole value, with any scheme, as in `Bearer sk_...`. Up to 8,192 bytes. Never returned.

  - `BetaClaudeTagBundleCredentialBasicAuthParam object`

    Send a username and password by HTTP Basic authentication.

    - `type: "basic"`

    - `password: string`

      The password, up to 8,192 bytes. It can be empty. Never returned.

    - `username: string`

      The username, 1 to 512 bytes. Never returned.

  - `BetaClaudeTagBundleCredentialGCPServiceAccountKeyAuthUpdate object`

    Send an access token that Claude Tag gets with a Google Cloud service-account key. A field left out is unchanged.

    - `type: "gcp_service_account_key"`

    - `key: optional string`

      The JSON key file of a Google Cloud service account. Required when the update changes another field of `auth` or lets the credential match requests that it did not match before. Never returned.

    - `scope: optional string`

      One or more OAuth scopes, separated by spaces.

    - `subject: optional string or null`

      The email address of the Google Workspace user to act as. Null acts as the service account.

  - `BetaClaudeTagBundleCredentialOAuth2JWTBearerAuthUpdate object`

    Send an access token that Claude Tag gets with a signed JWT (RFC 7523). A field left out is unchanged.

    - `type: "oauth2_jwt_bearer"`

    - `audience: optional string`

      The JWT's `aud` claim.

    - `issuer: optional string`

      The JWT's `iss` claim.

    - `jwt_lifetime_seconds: optional number or null`

      How many seconds each JWT is valid, 1 to 3,600. Null resets it to 300.

      format: int32

    - `private_key: optional string`

      An unencrypted RSA private key in PEM format. Required when the update changes another field of `auth` or lets the credential match requests that it did not match before. A new key sent alone keeps the current `token_endpoint`, so check that URL first. Never returned.

    - `scope: optional string or null`

      The JWT's `scope` claim. Null sends none.

    - `subject: optional string or null`

      The JWT's `sub` claim. Null sends none.

    - `token_endpoint: optional string`

      The HTTPS URL that exchanges the JWT for an access token.

- `display_name: optional string`

  A single-line name, up to 255 characters.

- `path_prefixes: optional array of string or null`

  The starts of the paths to send the credential to, as the whole list. Up to 8 entries of up to 128 bytes, each starting with `/`. Null or an empty list allows every path.

#### Returns

- `BetaClaudeTagBundleCredential object`

  A secret a Bundle holds for an outside service. Claude Tag adds it to the requests that a session sends to that service, and does not give it to the session.

  - `type: "bundle_credential"`

  - `id: string`

    The credential's identifier. Starts with `apc_`.

  - `allowed_hosts: array of string`

    The hosts the credential is sent to. An entry is a hostname, or `*.` followed by a domain, which covers the hosts under that domain and not the domain itself. Never empty.

  - `auth: BetaClaudeTagBundleCredentialAuth`

    How the credential authenticates.

    - `BetaClaudeTagBundleCredentialBearerAuth object`

      The credential sends fixed headers.

      - `type: "bearer"`

      - `headers: array of BetaClaudeTagBundleCredentialHeader`

        The headers it sends. Their values are never returned.

        - `name: string`

          The header's name.

    - `BetaClaudeTagBundleCredentialBasicAuth object`

      The credential sends a username and password by HTTP Basic authentication. Neither is returned.

      - `type: "basic"`

    - `BetaClaudeTagBundleCredentialAnthropicOIDCAuth object`

      A credential of the type `anthropic_oidc`, which is managed in claude.ai.

      - `type: "anthropic_oidc"`

    - `BetaClaudeTagBundleCredentialAWSSigV4Auth object`

      A credential of the type `aws_sigv4`, which is managed in claude.ai.

      - `type: "aws_sigv4"`

    - `BetaClaudeTagBundleCredentialBodyParamAuth object`

      A credential of the type `body_param`, which is managed in claude.ai.

      - `type: "body_param"`

    - `BetaClaudeTagBundleCredentialGCPServiceAccountKeyAuth object`

      An access token that Claude Tag gets with a Google Cloud service-account key.

      - `type: "gcp_service_account_key"`

      - `scope: string`

        The scope of its access tokens.

      - `subject: string or null`

        The email address of the Google Workspace user it acts as. Null when it acts as the service account.

    - `BetaClaudeTagBundleCredentialMCPOAuthAuth object`

      A credential of the type `mcp_oauth`, which is managed in claude.ai.

      - `type: "mcp_oauth"`

    - `BetaClaudeTagBundleCredentialOAuth2AuthorizationCodeAuth object`

      A credential of the type `oauth2_authorization_code`, which is managed in claude.ai.

      - `type: "oauth2_authorization_code"`

    - `BetaClaudeTagBundleCredentialOAuth2ClientCredentialsAuth object`

      A credential of the type `oauth2_client_credentials`, which is managed in claude.ai.

      - `type: "oauth2_client_credentials"`

    - `BetaClaudeTagBundleCredentialOAuth2JWTBearerAuth object`

      An access token that Claude Tag gets with a signed JWT (RFC 7523).

      - `type: "oauth2_jwt_bearer"`

      - `audience: string`

        The JWT's `aud` claim.

      - `issuer: string`

        The JWT's `iss` claim.

      - `jwt_lifetime_seconds: number`

        How many seconds each JWT is valid.

        format: int32

      - `scope: string or null`

        The JWT's `scope` claim. Null when it has none.

      - `subject: string or null`

        The JWT's `sub` claim. Null when it has none.

      - `token_endpoint: string`

        The URL that exchanges the JWT for an access token.

    - `BetaClaudeTagBundleCredentialGCPIAPAuth object`

      A credential of the type `gcp_iap`, which is managed in claude.ai.

      - `type: "gcp_iap"`

  - `bundle_id: string`

    The Bundle's identifier. Starts with `capp_`.

  - `created_at: string`

    Time the credential was created.

    format: date-time

  - `display_name: string`

    The credential's name. Always set.

  - `last_used_at: string or null`

    Time the credential was last sent. Null when it never was. It can trail the last use.

    format: date-time

  - `path_prefixes: array of string or null`

    The starts of the paths the credential is sent to. Empty when every path is allowed. Null when `read_only` is true.

  - `read_only: boolean`

    True when this API cannot update or delete the credential. A person changes it in claude.ai.

  - `updated_at: string`

    Time of the last change to the credential.

    format: date-time

#### Errors

Any method can also return the general [HTTP errors](https://platform.claude.com/docs/en/api/errors?sdk=http).

Each code below is the value of `error.details.error_code` in the response body.

- `bundle_attachment_not_supported` (HTTP status 400)

  The Bundle has an attachment this API does not support editing, so the Bundle can be changed only in claude.ai.

- `bundle_on_call` (HTTP status 400)

  This Bundle is managed in claude.ai and can't be changed through the API.

- `cmek_not_ruled_out` (HTTP status 400)

  The request is not supported for an organization that may use customer-managed encryption keys.

- `cmek_operation_unsupported` (HTTP status 400)

  The request is not supported for an organization that uses customer-managed encryption keys.

- `credential_auth_required` (HTTP status 400)

  The update lets the credential match a request that it did not match before, or changes a setting in `auth`, and leaves the secret out.

- `credential_host_not_allowed` (HTTP status 400)

  The request includes a host that no credential may reach.

- `credential_host_restricted` (HTTP status 400)

  The organization has a network rule that blocks requests to a host in the request or requires approval for them.

- `credential_limit_exceeded` (HTTP status 400)

  The Bundle holds as many credentials as it can. Only a create returns this.

- `credential_read_only` (HTTP status 400)

  The credential is read-only: it is changed in claude.ai.

- `api_key_scope_missing` (HTTP status 403)

  The API key lacks the scope the request needs: `read:claude_tag` for a read, `write:claude_tag` for a change.

- `claude_tag_writes_not_enabled` (HTTP status 403)

  Changes through the Claude Tag API are not enabled for the organization.

- `compliance_configuration_restricted` (HTTP status 403)

  The organization's compliance configuration does not let Claude Tag store anything new.

- `organization_level_scoped_api_key_required` (HTTP status 403)

  The credential is not a scoped API key that is bound at the organization level.

- `remote_sessions_not_enabled` (HTTP status 403)

  Remote sessions are not enabled for the organization.

- `credential_already_exists` (HTTP status 409)

  Another credential of the Bundle has the same `allowed_hosts` and `path_prefixes`.

- `credential_host_in_use` (HTTP status 409)

  `allowed_hosts` covers a host that a read-only credential of the Bundle also covers.

- `slack_channel_set_up_settings_conflict` (HTTP status 409)

  The request set the channel up, and something else then changed the channel or removed it. Nothing of `settings` was stored.

#### Example

```bash
curl https://api.anthropic.com/v1/organizations/claude_tag/bundles/$BUNDLE_ID/credentials/$CREDENTIAL_ID \
    -H 'Content-Type: application/json' \
    -H 'anthropic-version: 2026-10-21' \
    -H 'anthropic-beta: experimental-claude-tag-2026-10-21' \
    -H "Authorization: Bearer $ANTHROPIC_API_KEY" \
    -d '{
          "display_name": "Internal billing API"
        }'
```

##### Response (200)

```json
{
  "id": "apc_01SvpyRQK3nN6eH9uhRA7n1q",
  "allowed_hosts": [
    "api.example.com"
  ],
  "auth": {
    "headers": [
      {
        "name": "Authorization"
      }
    ],
    "type": "bearer"
  },
  "bundle_id": "capp_011CZkZjLP1cWxj5EtMmdgbq",
  "created_at": "2026-12-09T18:00:00Z",
  "display_name": "Internal billing API",
  "last_used_at": null,
  "path_prefixes": [
    "/api/v1/"
  ],
  "read_only": false,
  "type": "bundle_credential",
  "updated_at": "2026-12-09T18:00:00Z"
}
```

### Delete Bundle Credential

**DELETE** `/v1/organizations/claude_tag/bundles/{bundle_id}/credentials/{credential_id}`

Delete a credential and the access to hosts that it gave. Claude Tag stops sending it within about a minute. This does not revoke the secret at the service. You cannot undo a deletion.

#### Path parameters

- `bundle_id: string`

  The Bundle's identifier, starting with `capp_`.

- `credential_id: string`

  The credential's identifier, starting with `apc_`.

#### Headers

- `"anthropic-version": optional string`

  The version of the Claude API you want to use.

  Read more about versioning and our version history [here](https://platform.claude.com/docs/en/api/versioning?sdk=http).

- `"anthropic-beta": optional array of AnthropicBeta`

  This endpoint is in beta: requests must send `experimental-claude-tag-2026-10-21` in this header.

  - `string`

  - `"computer-use-2024-10-22"`

  - `"computer-use-2025-01-24"`

  - `"output-128k-2025-02-19"`

  - `"mcp-client-2025-04-04"`

  - `"mcp-client-2025-11-20"`

  - `"dev-full-thinking-2025-05-14"`

  - `"interleaved-thinking-2025-05-14"`

  - `"code-execution-2025-05-22"`

  - `"context-1m-2025-08-07"`

  - `"context-management-2025-06-27"`

  - `"model-context-window-exceeded-2025-08-26"`

  - `"fast-mode-2026-02-01"`

  - `"output-300k-2026-03-24"`

  - `"user-profiles-2026-03-24"`

  - `"user-profiles-2026-08-18"`

  - `"user-profiles-2026-09-04"`

  - `"advisor-tool-2026-03-01"`

  - `"managed-agents-2026-04-01"`

  - `"dreaming-2026-04-21"`

  - `"thinking-token-count-2026-05-13"`

  - `"server-side-fallback-2026-06-01"`

  - `"server-side-fallback-2026-07-01"`

  - `"fallback-credit-2026-06-01"`

  - `"fallback-credit-2026-07-01"`

  - `"agent-memory-2026-07-22"`

  - `"mid-conversation-tool-changes-2026-07-01"`

  - `"compact-2026-01-12"`

  - `"computer-use-2025-11-24"`

  - `"mcp-tunnels-2026-06-22"`

  - `"structured-outputs-2025-11-13"`

  - `"task-budgets-2026-03-13"`

  - `"thinking-display-updates-2026-08-18"`

  - `"mid-conversation-output-config-2026-07-01"`

  - `"thinking-binding-controls-2026-08-01"`

  - `"mid-conversation-system-clear-at-2026-08-21"`

  - `"compact-2026-09-04"`

  - `"inline-tools-2026-09-15"`

  - `"mcp-client-2026-09-15"`

  - `"ce-plugins-2026-09-01"`

  - `"spend-limit-reads-2026-09-26"`

  - `"telemetry-destinations-2026-08-11"`

  - `"webhooks-2026-10-07"`

  - `"admin-user-sign-out-2026-10-08"`

  - `"message-threads-2026-08-12"`

  - `"analytics-usage-cost-2026-08-24"`

  - `"experimental-claude-tag-2026-10-21"`

  - `"admin-ip-allowlist-2026-10-22"`

  - `"ce-claude-code-managed-settings-2026-10-06"`

  - `"ce-connectors-2026-09-16"`

  - `"ce-project-tags-2026-10-09"`

  - `"efs-2026-10-01"`

  - `"google-managed-data-controls-2026-09-01"`

  - `"mcp-client-2026-11-21"`

  - `"platform-efs-attestation-2026-11-05"`

  - `"resumption-2026-10-08"`

  - `"thinking-display-titles-2026-12-01"`

  - `"user-profiles-billing-2026-10-01"`

#### Returns

- `BetaClaudeTagDeletedBundleCredential object`

  Confirms that a credential was deleted.

  - `type: "bundle_credential_deleted"`

  - `bundle_credential_id: string`

    The identifier the credential had.

#### Errors

Any method can also return the general [HTTP errors](https://platform.claude.com/docs/en/api/errors?sdk=http).

Each code below is the value of `error.details.error_code` in the response body.

- `bundle_attachment_not_supported` (HTTP status 400)

  The Bundle has an attachment this API does not support editing, so the Bundle can be changed only in claude.ai.

- `bundle_on_call` (HTTP status 400)

  This Bundle is managed in claude.ai and can't be changed through the API.

- `credential_read_only` (HTTP status 400)

  The credential is read-only: it is changed in claude.ai.

- `api_key_scope_missing` (HTTP status 403)

  The API key lacks the scope the request needs: `read:claude_tag` for a read, `write:claude_tag` for a change.

- `claude_tag_credentials_not_enabled` (HTTP status 403)

  Bundle Credentials are not enabled for the organization. An organization owner can delete the credential in claude.ai.

- `claude_tag_writes_not_enabled` (HTTP status 403)

  Changes through the Claude Tag API are not enabled for the organization.

- `compliance_configuration_restricted` (HTTP status 403)

  The organization's compliance configuration does not let Claude Tag store anything new.

- `organization_level_scoped_api_key_required` (HTTP status 403)

  The credential is not a scoped API key that is bound at the organization level.

- `slack_channel_set_up_settings_conflict` (HTTP status 409)

  The request set the channel up, and something else then changed the channel or removed it. Nothing of `settings` was stored.

#### Example

```bash
curl https://api.anthropic.com/v1/organizations/claude_tag/bundles/$BUNDLE_ID/credentials/$CREDENTIAL_ID \
    -X DELETE \
    -H 'anthropic-version: 2026-10-21' \
    -H 'anthropic-beta: experimental-claude-tag-2026-10-21' \
    -H "Authorization: Bearer $ANTHROPIC_API_KEY"
```

##### Response (200)

```json
{
  "bundle_credential_id": "bundle_credential_id",
  "type": "bundle_credential_deleted"
}
```

## Claude Tag › Bundles › Domains

### List Bundle Domains

**GET** `/v1/organizations/claude_tag/bundles/{bundle_id}/domains`

List the hosts that a Bundle allows or blocks, newest first by `created_at`.

#### Path parameters

- `bundle_id: string`

  The Bundle's identifier, starting with `capp_`.

#### Query parameters

- `limit: optional number`

  Number of items to return per page, between 1 and 100. Defaults to 20.

  format: int32, maximum: 100

- `page: optional string`

  Opaque cursor from a previous response's `next_page`.

#### Headers

- `"anthropic-version": optional string`

  The version of the Claude API you want to use.

  Read more about versioning and our version history [here](https://platform.claude.com/docs/en/api/versioning?sdk=http).

- `"anthropic-beta": optional array of AnthropicBeta`

  This endpoint is in beta: requests must send `experimental-claude-tag-2026-10-21` in this header.

  - `string`

  - `"computer-use-2024-10-22"`

  - `"computer-use-2025-01-24"`

  - `"output-128k-2025-02-19"`

  - `"mcp-client-2025-04-04"`

  - `"mcp-client-2025-11-20"`

  - `"dev-full-thinking-2025-05-14"`

  - `"interleaved-thinking-2025-05-14"`

  - `"code-execution-2025-05-22"`

  - `"context-1m-2025-08-07"`

  - `"context-management-2025-06-27"`

  - `"model-context-window-exceeded-2025-08-26"`

  - `"fast-mode-2026-02-01"`

  - `"output-300k-2026-03-24"`

  - `"user-profiles-2026-03-24"`

  - `"user-profiles-2026-08-18"`

  - `"user-profiles-2026-09-04"`

  - `"advisor-tool-2026-03-01"`

  - `"managed-agents-2026-04-01"`

  - `"dreaming-2026-04-21"`

  - `"thinking-token-count-2026-05-13"`

  - `"server-side-fallback-2026-06-01"`

  - `"server-side-fallback-2026-07-01"`

  - `"fallback-credit-2026-06-01"`

  - `"fallback-credit-2026-07-01"`

  - `"agent-memory-2026-07-22"`

  - `"mid-conversation-tool-changes-2026-07-01"`

  - `"compact-2026-01-12"`

  - `"computer-use-2025-11-24"`

  - `"mcp-tunnels-2026-06-22"`

  - `"structured-outputs-2025-11-13"`

  - `"task-budgets-2026-03-13"`

  - `"thinking-display-updates-2026-08-18"`

  - `"mid-conversation-output-config-2026-07-01"`

  - `"thinking-binding-controls-2026-08-01"`

  - `"mid-conversation-system-clear-at-2026-08-21"`

  - `"compact-2026-09-04"`

  - `"inline-tools-2026-09-15"`

  - `"mcp-client-2026-09-15"`

  - `"ce-plugins-2026-09-01"`

  - `"spend-limit-reads-2026-09-26"`

  - `"telemetry-destinations-2026-08-11"`

  - `"webhooks-2026-10-07"`

  - `"admin-user-sign-out-2026-10-08"`

  - `"message-threads-2026-08-12"`

  - `"analytics-usage-cost-2026-08-24"`

  - `"experimental-claude-tag-2026-10-21"`

  - `"admin-ip-allowlist-2026-10-22"`

  - `"ce-claude-code-managed-settings-2026-10-06"`

  - `"ce-connectors-2026-09-16"`

  - `"ce-project-tags-2026-10-09"`

  - `"efs-2026-10-01"`

  - `"google-managed-data-controls-2026-09-01"`

  - `"mcp-client-2026-11-21"`

  - `"platform-efs-attestation-2026-11-05"`

  - `"resumption-2026-10-08"`

  - `"thinking-display-titles-2026-12-01"`

  - `"user-profiles-billing-2026-10-01"`

#### Returns

- `data: array of BetaClaudeTagBundleDomain`

  Bundle Domains on this page, newest first.

  - `type: "bundle_domain"`

  - `id: string`

    The Bundle Domain's identifier. Starts with `apr_`.

  - `action: BetaClaudeTagBundleDomainAction`

    What happens to those requests.

    - `BetaClaudeTagBundleDomainAllow object`

      Let the requests through.

      - `type: "allow"`

    - `BetaClaudeTagBundleDomainBlock object`

      Refuse the requests.

      - `type: "block"`

  - `bundle_id: string`

    The Bundle's identifier. Starts with `capp_`.

  - `created_at: string`

    Time the Bundle Domain was created.

    format: date-time

  - `match: BetaClaudeTagBundleDomainMatch`

    The requests it covers.

    - `condition: string or null`

      A CEL expression that the requests also fit. Null when there is none. This API cannot set it.

    - `hosts: array of string`

      The hosts. An entry is a hostname, or `*.` followed by a domain, which covers the hosts under that domain and not the domain itself. `["*"]` covers every host. Never empty.

    - `methods: array of BetaClaudeTagBundleDomainMethod or null`

      The HTTP methods. Null for every method.

      - `"GET"`

      - `"HEAD"`

      - `"POST"`

      - `"PUT"`

      - `"PATCH"`

      - `"DELETE"`

      - `"OPTIONS"`

    - `path_patterns: array of string or null`

      RE2 regular expressions for the paths. Null for every path.

    - `ports: array of number or null`

      The ports. Null for every port.

  - `read_only: boolean`

    True when this API cannot update or delete the Bundle Domain.

  - `updated_at: string`

    Time of the last change to the Bundle Domain.

    format: date-time

- `next_page: string or null`

  Cursor for the next page. Null on the last page.

#### Errors

Any method can also return the general [HTTP errors](https://platform.claude.com/docs/en/api/errors?sdk=http).

Each code below is the value of `error.details.error_code` in the response body.

- `api_key_scope_missing` (HTTP status 403)

  The API key lacks the scope the request needs: `read:claude_tag` for a read, `write:claude_tag` for a change.

- `claude_tag_writes_not_enabled` (HTTP status 403)

  Changes through the Claude Tag API are not enabled for the organization.

- `compliance_configuration_restricted` (HTTP status 403)

  The organization's compliance configuration does not let Claude Tag store anything new.

- `organization_level_scoped_api_key_required` (HTTP status 403)

  The credential is not a scoped API key that is bound at the organization level.

#### Example

```bash
curl https://api.anthropic.com/v1/organizations/claude_tag/bundles/$BUNDLE_ID/domains \
    -H 'anthropic-version: 2026-10-21' \
    -H 'anthropic-beta: experimental-claude-tag-2026-10-21' \
    -H "Authorization: Bearer $ANTHROPIC_API_KEY"
```

##### Response (200)

```json
{
  "data": [
    {
      "id": "apr_01SvpyRQK3nN6eH9uhRA7n1q",
      "action": {
        "type": "allow"
      },
      "bundle_id": "capp_011CZkZjLP1cWxj5EtMmdgbq",
      "created_at": "2026-12-01T17:00:00Z",
      "match": {
        "condition": null,
        "hosts": [
          "example.com"
        ],
        "methods": [
          "GET",
          "HEAD",
          "OPTIONS"
        ],
        "path_patterns": [
          "^/docs(/|$)"
        ],
        "ports": [
          443
        ]
      },
      "read_only": false,
      "type": "bundle_domain",
      "updated_at": "2026-12-01T17:00:00Z"
    }
  ],
  "next_page": "next_page"
}
```

### Create Bundle Domain

**POST** `/v1/organizations/claude_tag/bundles/{bundle_id}/domains`

Allow or block requests in the sessions that can use a Bundle. In an Anthropic-hosted environment, this does not apply to Claude's fetch tool or to API requests and Git operations on GitHub. A Bundle attached closer to the channel can override a block. Allowing a named host covers only `GET`, `HEAD`, and `OPTIONS` by default and stops other methods that only the environment allowed. The request can be sent again after a timeout or a 5xx: it returns 409 if the Bundle Domain was stored.

#### Path parameters

- `bundle_id: string`

  The Bundle's identifier, starting with `capp_`.

#### Headers

- `"anthropic-version": optional string`

  The version of the Claude API you want to use.

  Read more about versioning and our version history [here](https://platform.claude.com/docs/en/api/versioning?sdk=http).

- `"anthropic-beta": optional array of AnthropicBeta`

  This endpoint is in beta: requests must send `experimental-claude-tag-2026-10-21` in this header.

  - `string`

  - `"computer-use-2024-10-22"`

  - `"computer-use-2025-01-24"`

  - `"output-128k-2025-02-19"`

  - `"mcp-client-2025-04-04"`

  - `"mcp-client-2025-11-20"`

  - `"dev-full-thinking-2025-05-14"`

  - `"interleaved-thinking-2025-05-14"`

  - `"code-execution-2025-05-22"`

  - `"context-1m-2025-08-07"`

  - `"context-management-2025-06-27"`

  - `"model-context-window-exceeded-2025-08-26"`

  - `"fast-mode-2026-02-01"`

  - `"output-300k-2026-03-24"`

  - `"user-profiles-2026-03-24"`

  - `"user-profiles-2026-08-18"`

  - `"user-profiles-2026-09-04"`

  - `"advisor-tool-2026-03-01"`

  - `"managed-agents-2026-04-01"`

  - `"dreaming-2026-04-21"`

  - `"thinking-token-count-2026-05-13"`

  - `"server-side-fallback-2026-06-01"`

  - `"server-side-fallback-2026-07-01"`

  - `"fallback-credit-2026-06-01"`

  - `"fallback-credit-2026-07-01"`

  - `"agent-memory-2026-07-22"`

  - `"mid-conversation-tool-changes-2026-07-01"`

  - `"compact-2026-01-12"`

  - `"computer-use-2025-11-24"`

  - `"mcp-tunnels-2026-06-22"`

  - `"structured-outputs-2025-11-13"`

  - `"task-budgets-2026-03-13"`

  - `"thinking-display-updates-2026-08-18"`

  - `"mid-conversation-output-config-2026-07-01"`

  - `"thinking-binding-controls-2026-08-01"`

  - `"mid-conversation-system-clear-at-2026-08-21"`

  - `"compact-2026-09-04"`

  - `"inline-tools-2026-09-15"`

  - `"mcp-client-2026-09-15"`

  - `"ce-plugins-2026-09-01"`

  - `"spend-limit-reads-2026-09-26"`

  - `"telemetry-destinations-2026-08-11"`

  - `"webhooks-2026-10-07"`

  - `"admin-user-sign-out-2026-10-08"`

  - `"message-threads-2026-08-12"`

  - `"analytics-usage-cost-2026-08-24"`

  - `"experimental-claude-tag-2026-10-21"`

  - `"admin-ip-allowlist-2026-10-22"`

  - `"ce-claude-code-managed-settings-2026-10-06"`

  - `"ce-connectors-2026-09-16"`

  - `"ce-project-tags-2026-10-09"`

  - `"efs-2026-10-01"`

  - `"google-managed-data-controls-2026-09-01"`

  - `"mcp-client-2026-11-21"`

  - `"platform-efs-attestation-2026-11-05"`

  - `"resumption-2026-10-08"`

  - `"thinking-display-titles-2026-12-01"`

  - `"user-profiles-billing-2026-10-01"`

#### Body parameters

- `action: BetaClaudeTagBundleDomainAction`

  What happens to those requests.

  - `BetaClaudeTagBundleDomainAllow object`

    Let the requests through.

    - `type: "allow"`

  - `BetaClaudeTagBundleDomainBlock object`

    Refuse the requests.

    - `type: "block"`

- `match: BetaClaudeTagBundleDomainMatchParam`

  The requests to cover.

  - `hosts: array of string`

    The hosts. An entry is a hostname, or `*.` followed by a domain. `*.example.com` does not cover `example.com` itself. To allow every host, send `["*"]`. You cannot use `*` in a block or with other hosts.

  - `methods: optional array of BetaClaudeTagBundleDomainMethod or null`

    The HTTP methods. Null covers every method, including `POST` and `DELETE`. Defaults to `GET`, `HEAD`, and `OPTIONS` for an allow and to every method for a block.

    - `"GET"`

    - `"HEAD"`

    - `"POST"`

    - `"PUT"`

    - `"PATCH"`

    - `"DELETE"`

    - `"OPTIONS"`

  - `path_patterns: optional array of string or null`

    RE2 regular expressions for the paths. A pattern can match anywhere in the path. Null, the default, covers every path.

  - `ports: optional array of number or null`

    The port numbers. Defaults to `[443]` for an allow, and to null, which covers every port, for a block. It cannot be null for an allow.

#### Returns

- `BetaClaudeTagBundleDomain object`

  A network rule of a Bundle. It allows or blocks requests in the sessions that can use the Bundle.

  - `type: "bundle_domain"`

  - `id: string`

    The Bundle Domain's identifier. Starts with `apr_`.

  - `action: BetaClaudeTagBundleDomainAction`

    What happens to those requests.

    - `BetaClaudeTagBundleDomainAllow object`

      Let the requests through.

      - `type: "allow"`

    - `BetaClaudeTagBundleDomainBlock object`

      Refuse the requests.

      - `type: "block"`

  - `bundle_id: string`

    The Bundle's identifier. Starts with `capp_`.

  - `created_at: string`

    Time the Bundle Domain was created.

    format: date-time

  - `match: BetaClaudeTagBundleDomainMatch`

    The requests it covers.

    - `condition: string or null`

      A CEL expression that the requests also fit. Null when there is none. This API cannot set it.

    - `hosts: array of string`

      The hosts. An entry is a hostname, or `*.` followed by a domain, which covers the hosts under that domain and not the domain itself. `["*"]` covers every host. Never empty.

    - `methods: array of BetaClaudeTagBundleDomainMethod or null`

      The HTTP methods. Null for every method.

      - `"GET"`

      - `"HEAD"`

      - `"POST"`

      - `"PUT"`

      - `"PATCH"`

      - `"DELETE"`

      - `"OPTIONS"`

    - `path_patterns: array of string or null`

      RE2 regular expressions for the paths. Null for every path.

    - `ports: array of number or null`

      The ports. Null for every port.

  - `read_only: boolean`

    True when this API cannot update or delete the Bundle Domain.

  - `updated_at: string`

    Time of the last change to the Bundle Domain.

    format: date-time

#### Errors

Any method can also return the general [HTTP errors](https://platform.claude.com/docs/en/api/errors?sdk=http).

Each code below is the value of `error.details.error_code` in the response body.

- `bundle_attachment_not_supported` (HTTP status 400)

  The Bundle has an attachment this API does not support editing, so the Bundle can be changed only in claude.ai.

- `bundle_on_call` (HTTP status 400)

  This Bundle is managed in claude.ai and can't be changed through the API.

- `cmek_not_ruled_out` (HTTP status 400)

  The request is not supported for an organization that may use customer-managed encryption keys.

- `cmek_operation_unsupported` (HTTP status 400)

  The request is not supported for an organization that uses customer-managed encryption keys.

- `credential_host_restricted` (HTTP status 400)

  The organization has a network rule that blocks requests to a host in the request or requires approval for them.

- `domain_limit_exceeded` (HTTP status 400)

  The Bundle holds as many Bundle Domains as it can. Only a create returns this.

- `api_key_scope_missing` (HTTP status 403)

  The API key lacks the scope the request needs: `read:claude_tag` for a read, `write:claude_tag` for a change.

- `claude_tag_writes_not_enabled` (HTTP status 403)

  Changes through the Claude Tag API are not enabled for the organization.

- `compliance_configuration_restricted` (HTTP status 403)

  The organization's compliance configuration does not let Claude Tag store anything new.

- `organization_level_scoped_api_key_required` (HTTP status 403)

  The credential is not a scoped API key that is bound at the organization level.

- `remote_sessions_not_enabled` (HTTP status 403)

  Remote sessions are not enabled for the organization.

- `domain_already_exists` (HTTP status 409)

  Another Bundle Domain of the Bundle has the same `match` and `action`.

#### Example

```bash
curl https://api.anthropic.com/v1/organizations/claude_tag/bundles/$BUNDLE_ID/domains \
    -H 'Content-Type: application/json' \
    -H 'anthropic-version: 2026-10-21' \
    -H 'anthropic-beta: experimental-claude-tag-2026-10-21' \
    -H "Authorization: Bearer $ANTHROPIC_API_KEY" \
    -d '{
          "action": {
            "type": "allow"
          },
          "match": {
            "hosts": [
              "example.com"
            ]
          }
        }'
```

##### Response (200)

```json
{
  "id": "apr_01SvpyRQK3nN6eH9uhRA7n1q",
  "action": {
    "type": "allow"
  },
  "bundle_id": "capp_011CZkZjLP1cWxj5EtMmdgbq",
  "created_at": "2026-12-01T17:00:00Z",
  "match": {
    "condition": null,
    "hosts": [
      "example.com"
    ],
    "methods": [
      "GET",
      "HEAD",
      "OPTIONS"
    ],
    "path_patterns": [
      "^/docs(/|$)"
    ],
    "ports": [
      443
    ]
  },
  "read_only": false,
  "type": "bundle_domain",
  "updated_at": "2026-12-01T17:00:00Z"
}
```

### Get Bundle Domain

**GET** `/v1/organizations/claude_tag/bundles/{bundle_id}/domains/{domain_id}`

Get one Bundle Domain.

#### Path parameters

- `bundle_id: string`

  The Bundle's identifier, starting with `capp_`.

- `domain_id: string`

  The Bundle Domain's identifier, starting with `apr_`.

#### Headers

- `"anthropic-version": optional string`

  The version of the Claude API you want to use.

  Read more about versioning and our version history [here](https://platform.claude.com/docs/en/api/versioning?sdk=http).

- `"anthropic-beta": optional array of AnthropicBeta`

  This endpoint is in beta: requests must send `experimental-claude-tag-2026-10-21` in this header.

  - `string`

  - `"computer-use-2024-10-22"`

  - `"computer-use-2025-01-24"`

  - `"output-128k-2025-02-19"`

  - `"mcp-client-2025-04-04"`

  - `"mcp-client-2025-11-20"`

  - `"dev-full-thinking-2025-05-14"`

  - `"interleaved-thinking-2025-05-14"`

  - `"code-execution-2025-05-22"`

  - `"context-1m-2025-08-07"`

  - `"context-management-2025-06-27"`

  - `"model-context-window-exceeded-2025-08-26"`

  - `"fast-mode-2026-02-01"`

  - `"output-300k-2026-03-24"`

  - `"user-profiles-2026-03-24"`

  - `"user-profiles-2026-08-18"`

  - `"user-profiles-2026-09-04"`

  - `"advisor-tool-2026-03-01"`

  - `"managed-agents-2026-04-01"`

  - `"dreaming-2026-04-21"`

  - `"thinking-token-count-2026-05-13"`

  - `"server-side-fallback-2026-06-01"`

  - `"server-side-fallback-2026-07-01"`

  - `"fallback-credit-2026-06-01"`

  - `"fallback-credit-2026-07-01"`

  - `"agent-memory-2026-07-22"`

  - `"mid-conversation-tool-changes-2026-07-01"`

  - `"compact-2026-01-12"`

  - `"computer-use-2025-11-24"`

  - `"mcp-tunnels-2026-06-22"`

  - `"structured-outputs-2025-11-13"`

  - `"task-budgets-2026-03-13"`

  - `"thinking-display-updates-2026-08-18"`

  - `"mid-conversation-output-config-2026-07-01"`

  - `"thinking-binding-controls-2026-08-01"`

  - `"mid-conversation-system-clear-at-2026-08-21"`

  - `"compact-2026-09-04"`

  - `"inline-tools-2026-09-15"`

  - `"mcp-client-2026-09-15"`

  - `"ce-plugins-2026-09-01"`

  - `"spend-limit-reads-2026-09-26"`

  - `"telemetry-destinations-2026-08-11"`

  - `"webhooks-2026-10-07"`

  - `"admin-user-sign-out-2026-10-08"`

  - `"message-threads-2026-08-12"`

  - `"analytics-usage-cost-2026-08-24"`

  - `"experimental-claude-tag-2026-10-21"`

  - `"admin-ip-allowlist-2026-10-22"`

  - `"ce-claude-code-managed-settings-2026-10-06"`

  - `"ce-connectors-2026-09-16"`

  - `"ce-project-tags-2026-10-09"`

  - `"efs-2026-10-01"`

  - `"google-managed-data-controls-2026-09-01"`

  - `"mcp-client-2026-11-21"`

  - `"platform-efs-attestation-2026-11-05"`

  - `"resumption-2026-10-08"`

  - `"thinking-display-titles-2026-12-01"`

  - `"user-profiles-billing-2026-10-01"`

#### Returns

- `BetaClaudeTagBundleDomain object`

  A network rule of a Bundle. It allows or blocks requests in the sessions that can use the Bundle.

  - `type: "bundle_domain"`

  - `id: string`

    The Bundle Domain's identifier. Starts with `apr_`.

  - `action: BetaClaudeTagBundleDomainAction`

    What happens to those requests.

    - `BetaClaudeTagBundleDomainAllow object`

      Let the requests through.

      - `type: "allow"`

    - `BetaClaudeTagBundleDomainBlock object`

      Refuse the requests.

      - `type: "block"`

  - `bundle_id: string`

    The Bundle's identifier. Starts with `capp_`.

  - `created_at: string`

    Time the Bundle Domain was created.

    format: date-time

  - `match: BetaClaudeTagBundleDomainMatch`

    The requests it covers.

    - `condition: string or null`

      A CEL expression that the requests also fit. Null when there is none. This API cannot set it.

    - `hosts: array of string`

      The hosts. An entry is a hostname, or `*.` followed by a domain, which covers the hosts under that domain and not the domain itself. `["*"]` covers every host. Never empty.

    - `methods: array of BetaClaudeTagBundleDomainMethod or null`

      The HTTP methods. Null for every method.

      - `"GET"`

      - `"HEAD"`

      - `"POST"`

      - `"PUT"`

      - `"PATCH"`

      - `"DELETE"`

      - `"OPTIONS"`

    - `path_patterns: array of string or null`

      RE2 regular expressions for the paths. Null for every path.

    - `ports: array of number or null`

      The ports. Null for every port.

  - `read_only: boolean`

    True when this API cannot update or delete the Bundle Domain.

  - `updated_at: string`

    Time of the last change to the Bundle Domain.

    format: date-time

#### Errors

Any method can also return the general [HTTP errors](https://platform.claude.com/docs/en/api/errors?sdk=http).

Each code below is the value of `error.details.error_code` in the response body.

- `api_key_scope_missing` (HTTP status 403)

  The API key lacks the scope the request needs: `read:claude_tag` for a read, `write:claude_tag` for a change.

- `claude_tag_writes_not_enabled` (HTTP status 403)

  Changes through the Claude Tag API are not enabled for the organization.

- `compliance_configuration_restricted` (HTTP status 403)

  The organization's compliance configuration does not let Claude Tag store anything new.

- `organization_level_scoped_api_key_required` (HTTP status 403)

  The credential is not a scoped API key that is bound at the organization level.

#### Example

```bash
curl https://api.anthropic.com/v1/organizations/claude_tag/bundles/$BUNDLE_ID/domains/$DOMAIN_ID \
    -H 'anthropic-version: 2026-10-21' \
    -H 'anthropic-beta: experimental-claude-tag-2026-10-21' \
    -H "Authorization: Bearer $ANTHROPIC_API_KEY"
```

##### Response (200)

```json
{
  "id": "apr_01SvpyRQK3nN6eH9uhRA7n1q",
  "action": {
    "type": "allow"
  },
  "bundle_id": "capp_011CZkZjLP1cWxj5EtMmdgbq",
  "created_at": "2026-12-01T17:00:00Z",
  "match": {
    "condition": null,
    "hosts": [
      "example.com"
    ],
    "methods": [
      "GET",
      "HEAD",
      "OPTIONS"
    ],
    "path_patterns": [
      "^/docs(/|$)"
    ],
    "ports": [
      443
    ]
  },
  "read_only": false,
  "type": "bundle_domain",
  "updated_at": "2026-12-01T17:00:00Z"
}
```

### Update Bundle Domain

**POST** `/v1/organizations/claude_tag/bundles/{bundle_id}/domains/{domain_id}`

Change a Bundle Domain. It keeps its identifier. A field left out is unchanged, also inside `match`. A change of `action` must also send `ports`, `methods`, and `path_patterns`.

#### Path parameters

- `bundle_id: string`

  The Bundle's identifier, starting with `capp_`.

- `domain_id: string`

  The Bundle Domain's identifier, starting with `apr_`.

#### Headers

- `"anthropic-version": optional string`

  The version of the Claude API you want to use.

  Read more about versioning and our version history [here](https://platform.claude.com/docs/en/api/versioning?sdk=http).

- `"anthropic-beta": optional array of AnthropicBeta`

  This endpoint is in beta: requests must send `experimental-claude-tag-2026-10-21` in this header.

  - `string`

  - `"computer-use-2024-10-22"`

  - `"computer-use-2025-01-24"`

  - `"output-128k-2025-02-19"`

  - `"mcp-client-2025-04-04"`

  - `"mcp-client-2025-11-20"`

  - `"dev-full-thinking-2025-05-14"`

  - `"interleaved-thinking-2025-05-14"`

  - `"code-execution-2025-05-22"`

  - `"context-1m-2025-08-07"`

  - `"context-management-2025-06-27"`

  - `"model-context-window-exceeded-2025-08-26"`

  - `"fast-mode-2026-02-01"`

  - `"output-300k-2026-03-24"`

  - `"user-profiles-2026-03-24"`

  - `"user-profiles-2026-08-18"`

  - `"user-profiles-2026-09-04"`

  - `"advisor-tool-2026-03-01"`

  - `"managed-agents-2026-04-01"`

  - `"dreaming-2026-04-21"`

  - `"thinking-token-count-2026-05-13"`

  - `"server-side-fallback-2026-06-01"`

  - `"server-side-fallback-2026-07-01"`

  - `"fallback-credit-2026-06-01"`

  - `"fallback-credit-2026-07-01"`

  - `"agent-memory-2026-07-22"`

  - `"mid-conversation-tool-changes-2026-07-01"`

  - `"compact-2026-01-12"`

  - `"computer-use-2025-11-24"`

  - `"mcp-tunnels-2026-06-22"`

  - `"structured-outputs-2025-11-13"`

  - `"task-budgets-2026-03-13"`

  - `"thinking-display-updates-2026-08-18"`

  - `"mid-conversation-output-config-2026-07-01"`

  - `"thinking-binding-controls-2026-08-01"`

  - `"mid-conversation-system-clear-at-2026-08-21"`

  - `"compact-2026-09-04"`

  - `"inline-tools-2026-09-15"`

  - `"mcp-client-2026-09-15"`

  - `"ce-plugins-2026-09-01"`

  - `"spend-limit-reads-2026-09-26"`

  - `"telemetry-destinations-2026-08-11"`

  - `"webhooks-2026-10-07"`

  - `"admin-user-sign-out-2026-10-08"`

  - `"message-threads-2026-08-12"`

  - `"analytics-usage-cost-2026-08-24"`

  - `"experimental-claude-tag-2026-10-21"`

  - `"admin-ip-allowlist-2026-10-22"`

  - `"ce-claude-code-managed-settings-2026-10-06"`

  - `"ce-connectors-2026-09-16"`

  - `"ce-project-tags-2026-10-09"`

  - `"efs-2026-10-01"`

  - `"google-managed-data-controls-2026-09-01"`

  - `"mcp-client-2026-11-21"`

  - `"platform-efs-attestation-2026-11-05"`

  - `"resumption-2026-10-08"`

  - `"thinking-display-titles-2026-12-01"`

  - `"user-profiles-billing-2026-10-01"`

#### Body parameters

- `action: optional BetaClaudeTagBundleDomainAction`

  What happens to those requests.

  - `BetaClaudeTagBundleDomainAllow object`

    Let the requests through.

    - `type: "allow"`

  - `BetaClaudeTagBundleDomainBlock object`

    Refuse the requests.

    - `type: "block"`

- `match: optional BetaClaudeTagBundleDomainMatchUpdate`

  The requests to cover.

  - `hosts: optional array of string`

    The hosts, as the whole list. An entry is a hostname, or `*.` followed by a domain. `*.example.com` does not cover `example.com` itself. To allow every host, send `["*"]`. You cannot use `*` in a block or with other hosts.

  - `methods: optional array of BetaClaudeTagBundleDomainMethod or null`

    The HTTP methods, as the whole list. Null covers every method, including `POST` and `DELETE`.

    - `"GET"`

    - `"HEAD"`

    - `"POST"`

    - `"PUT"`

    - `"PATCH"`

    - `"DELETE"`

    - `"OPTIONS"`

  - `path_patterns: optional array of string or null`

    RE2 regular expressions for the paths, as the whole list. A pattern can match anywhere in the path. Null covers every path.

  - `ports: optional array of number or null`

    The port numbers, as the whole list. Null covers every port. It cannot be null for an allow.

#### Returns

- `BetaClaudeTagBundleDomain object`

  A network rule of a Bundle. It allows or blocks requests in the sessions that can use the Bundle.

  - `type: "bundle_domain"`

  - `id: string`

    The Bundle Domain's identifier. Starts with `apr_`.

  - `action: BetaClaudeTagBundleDomainAction`

    What happens to those requests.

    - `BetaClaudeTagBundleDomainAllow object`

      Let the requests through.

      - `type: "allow"`

    - `BetaClaudeTagBundleDomainBlock object`

      Refuse the requests.

      - `type: "block"`

  - `bundle_id: string`

    The Bundle's identifier. Starts with `capp_`.

  - `created_at: string`

    Time the Bundle Domain was created.

    format: date-time

  - `match: BetaClaudeTagBundleDomainMatch`

    The requests it covers.

    - `condition: string or null`

      A CEL expression that the requests also fit. Null when there is none. This API cannot set it.

    - `hosts: array of string`

      The hosts. An entry is a hostname, or `*.` followed by a domain, which covers the hosts under that domain and not the domain itself. `["*"]` covers every host. Never empty.

    - `methods: array of BetaClaudeTagBundleDomainMethod or null`

      The HTTP methods. Null for every method.

      - `"GET"`

      - `"HEAD"`

      - `"POST"`

      - `"PUT"`

      - `"PATCH"`

      - `"DELETE"`

      - `"OPTIONS"`

    - `path_patterns: array of string or null`

      RE2 regular expressions for the paths. Null for every path.

    - `ports: array of number or null`

      The ports. Null for every port.

  - `read_only: boolean`

    True when this API cannot update or delete the Bundle Domain.

  - `updated_at: string`

    Time of the last change to the Bundle Domain.

    format: date-time

#### Errors

Any method can also return the general [HTTP errors](https://platform.claude.com/docs/en/api/errors?sdk=http).

Each code below is the value of `error.details.error_code` in the response body.

- `bundle_attachment_not_supported` (HTTP status 400)

  The Bundle has an attachment this API does not support editing, so the Bundle can be changed only in claude.ai.

- `bundle_on_call` (HTTP status 400)

  This Bundle is managed in claude.ai and can't be changed through the API.

- `cmek_not_ruled_out` (HTTP status 400)

  The request is not supported for an organization that may use customer-managed encryption keys.

- `cmek_operation_unsupported` (HTTP status 400)

  The request is not supported for an organization that uses customer-managed encryption keys.

- `credential_host_restricted` (HTTP status 400)

  The organization has a network rule that blocks requests to a host in the request or requires approval for them.

- `domain_limit_exceeded` (HTTP status 400)

  The Bundle holds as many Bundle Domains as it can. Only a create returns this.

- `domain_read_only` (HTTP status 400)

  The Bundle Domain is read-only.

- `api_key_scope_missing` (HTTP status 403)

  The API key lacks the scope the request needs: `read:claude_tag` for a read, `write:claude_tag` for a change.

- `claude_tag_writes_not_enabled` (HTTP status 403)

  Changes through the Claude Tag API are not enabled for the organization.

- `compliance_configuration_restricted` (HTTP status 403)

  The organization's compliance configuration does not let Claude Tag store anything new.

- `organization_level_scoped_api_key_required` (HTTP status 403)

  The credential is not a scoped API key that is bound at the organization level.

- `remote_sessions_not_enabled` (HTTP status 403)

  Remote sessions are not enabled for the organization.

- `domain_already_exists` (HTTP status 409)

  Another Bundle Domain of the Bundle has the same `match` and `action`.

- `slack_channel_set_up_settings_conflict` (HTTP status 409)

  The request set the channel up, and something else then changed the channel or removed it. Nothing of `settings` was stored.

#### Example

```bash
curl https://api.anthropic.com/v1/organizations/claude_tag/bundles/$BUNDLE_ID/domains/$DOMAIN_ID \
    -H 'Content-Type: application/json' \
    -H 'anthropic-version: 2026-10-21' \
    -H 'anthropic-beta: experimental-claude-tag-2026-10-21' \
    -H "Authorization: Bearer $ANTHROPIC_API_KEY" \
    -d '{
          "match": {
            "hosts": [
              "example.com",
              "*.example.com"
            ]
          }
        }'
```

##### Response (200)

```json
{
  "id": "apr_01SvpyRQK3nN6eH9uhRA7n1q",
  "action": {
    "type": "allow"
  },
  "bundle_id": "capp_011CZkZjLP1cWxj5EtMmdgbq",
  "created_at": "2026-12-01T17:00:00Z",
  "match": {
    "condition": null,
    "hosts": [
      "example.com"
    ],
    "methods": [
      "GET",
      "HEAD",
      "OPTIONS"
    ],
    "path_patterns": [
      "^/docs(/|$)"
    ],
    "ports": [
      443
    ]
  },
  "read_only": false,
  "type": "bundle_domain",
  "updated_at": "2026-12-01T17:00:00Z"
}
```

### Delete Bundle Domain

**DELETE** `/v1/organizations/claude_tag/bundles/{bundle_id}/domains/{domain_id}`

Delete a Bundle Domain. Requests that it allowed or blocked are then decided by what else covers them.

#### Path parameters

- `bundle_id: string`

  The Bundle's identifier, starting with `capp_`.

- `domain_id: string`

  The Bundle Domain's identifier, starting with `apr_`.

#### Headers

- `"anthropic-version": optional string`

  The version of the Claude API you want to use.

  Read more about versioning and our version history [here](https://platform.claude.com/docs/en/api/versioning?sdk=http).

- `"anthropic-beta": optional array of AnthropicBeta`

  This endpoint is in beta: requests must send `experimental-claude-tag-2026-10-21` in this header.

  - `string`

  - `"computer-use-2024-10-22"`

  - `"computer-use-2025-01-24"`

  - `"output-128k-2025-02-19"`

  - `"mcp-client-2025-04-04"`

  - `"mcp-client-2025-11-20"`

  - `"dev-full-thinking-2025-05-14"`

  - `"interleaved-thinking-2025-05-14"`

  - `"code-execution-2025-05-22"`

  - `"context-1m-2025-08-07"`

  - `"context-management-2025-06-27"`

  - `"model-context-window-exceeded-2025-08-26"`

  - `"fast-mode-2026-02-01"`

  - `"output-300k-2026-03-24"`

  - `"user-profiles-2026-03-24"`

  - `"user-profiles-2026-08-18"`

  - `"user-profiles-2026-09-04"`

  - `"advisor-tool-2026-03-01"`

  - `"managed-agents-2026-04-01"`

  - `"dreaming-2026-04-21"`

  - `"thinking-token-count-2026-05-13"`

  - `"server-side-fallback-2026-06-01"`

  - `"server-side-fallback-2026-07-01"`

  - `"fallback-credit-2026-06-01"`

  - `"fallback-credit-2026-07-01"`

  - `"agent-memory-2026-07-22"`

  - `"mid-conversation-tool-changes-2026-07-01"`

  - `"compact-2026-01-12"`

  - `"computer-use-2025-11-24"`

  - `"mcp-tunnels-2026-06-22"`

  - `"structured-outputs-2025-11-13"`

  - `"task-budgets-2026-03-13"`

  - `"thinking-display-updates-2026-08-18"`

  - `"mid-conversation-output-config-2026-07-01"`

  - `"thinking-binding-controls-2026-08-01"`

  - `"mid-conversation-system-clear-at-2026-08-21"`

  - `"compact-2026-09-04"`

  - `"inline-tools-2026-09-15"`

  - `"mcp-client-2026-09-15"`

  - `"ce-plugins-2026-09-01"`

  - `"spend-limit-reads-2026-09-26"`

  - `"telemetry-destinations-2026-08-11"`

  - `"webhooks-2026-10-07"`

  - `"admin-user-sign-out-2026-10-08"`

  - `"message-threads-2026-08-12"`

  - `"analytics-usage-cost-2026-08-24"`

  - `"experimental-claude-tag-2026-10-21"`

  - `"admin-ip-allowlist-2026-10-22"`

  - `"ce-claude-code-managed-settings-2026-10-06"`

  - `"ce-connectors-2026-09-16"`

  - `"ce-project-tags-2026-10-09"`

  - `"efs-2026-10-01"`

  - `"google-managed-data-controls-2026-09-01"`

  - `"mcp-client-2026-11-21"`

  - `"platform-efs-attestation-2026-11-05"`

  - `"resumption-2026-10-08"`

  - `"thinking-display-titles-2026-12-01"`

  - `"user-profiles-billing-2026-10-01"`

#### Returns

- `BetaClaudeTagDeletedBundleDomain object`

  Confirms that a Bundle Domain was deleted.

  - `type: "bundle_domain_deleted"`

  - `bundle_domain_id: string`

    The identifier the Bundle Domain had.

#### Errors

Any method can also return the general [HTTP errors](https://platform.claude.com/docs/en/api/errors?sdk=http).

Each code below is the value of `error.details.error_code` in the response body.

- `bundle_attachment_not_supported` (HTTP status 400)

  The Bundle has an attachment this API does not support editing, so the Bundle can be changed only in claude.ai.

- `bundle_on_call` (HTTP status 400)

  This Bundle is managed in claude.ai and can't be changed through the API.

- `domain_read_only` (HTTP status 400)

  The Bundle Domain is read-only.

- `api_key_scope_missing` (HTTP status 403)

  The API key lacks the scope the request needs: `read:claude_tag` for a read, `write:claude_tag` for a change.

- `claude_tag_writes_not_enabled` (HTTP status 403)

  Changes through the Claude Tag API are not enabled for the organization.

- `compliance_configuration_restricted` (HTTP status 403)

  The organization's compliance configuration does not let Claude Tag store anything new.

- `organization_level_scoped_api_key_required` (HTTP status 403)

  The credential is not a scoped API key that is bound at the organization level.

- `slack_channel_set_up_settings_conflict` (HTTP status 409)

  The request set the channel up, and something else then changed the channel or removed it. Nothing of `settings` was stored.

#### Example

```bash
curl https://api.anthropic.com/v1/organizations/claude_tag/bundles/$BUNDLE_ID/domains/$DOMAIN_ID \
    -X DELETE \
    -H 'anthropic-version: 2026-10-21' \
    -H 'anthropic-beta: experimental-claude-tag-2026-10-21' \
    -H "Authorization: Bearer $ANTHROPIC_API_KEY"
```

##### Response (200)

```json
{
  "bundle_domain_id": "bundle_domain_id",
  "type": "bundle_domain_deleted"
}
```

## Claude Tag › Bundles › Targets

### List Bundle Targets

**GET** `/v1/organizations/claude_tag/bundles/{bundle_id}/targets`

List the Slack channels and Slack workspaces a Bundle is attached to, newest first by `created_at`. Only channels and workspaces the organization owns are listed; a Bundle that is attached to anything else has no Bundle Target for it.

#### Path parameters

- `bundle_id: string`

  The Bundle's identifier, starting with `capp_`.

#### Query parameters

- `limit: optional number`

  Number of items to return per page, between 1 and 100. Defaults to 20.

  format: int32, maximum: 100

- `page: optional string`

  Opaque cursor from a previous response's `next_page`.

#### Headers

- `"anthropic-version": optional string`

  The version of the Claude API you want to use.

  Read more about versioning and our version history [here](https://platform.claude.com/docs/en/api/versioning?sdk=http).

- `"anthropic-beta": optional array of AnthropicBeta`

  This endpoint is in beta: requests must send `experimental-claude-tag-2026-10-21` in this header.

  - `string`

  - `"computer-use-2024-10-22"`

  - `"computer-use-2025-01-24"`

  - `"output-128k-2025-02-19"`

  - `"mcp-client-2025-04-04"`

  - `"mcp-client-2025-11-20"`

  - `"dev-full-thinking-2025-05-14"`

  - `"interleaved-thinking-2025-05-14"`

  - `"code-execution-2025-05-22"`

  - `"context-1m-2025-08-07"`

  - `"context-management-2025-06-27"`

  - `"model-context-window-exceeded-2025-08-26"`

  - `"fast-mode-2026-02-01"`

  - `"output-300k-2026-03-24"`

  - `"user-profiles-2026-03-24"`

  - `"user-profiles-2026-08-18"`

  - `"user-profiles-2026-09-04"`

  - `"advisor-tool-2026-03-01"`

  - `"managed-agents-2026-04-01"`

  - `"dreaming-2026-04-21"`

  - `"thinking-token-count-2026-05-13"`

  - `"server-side-fallback-2026-06-01"`

  - `"server-side-fallback-2026-07-01"`

  - `"fallback-credit-2026-06-01"`

  - `"fallback-credit-2026-07-01"`

  - `"agent-memory-2026-07-22"`

  - `"mid-conversation-tool-changes-2026-07-01"`

  - `"compact-2026-01-12"`

  - `"computer-use-2025-11-24"`

  - `"mcp-tunnels-2026-06-22"`

  - `"structured-outputs-2025-11-13"`

  - `"task-budgets-2026-03-13"`

  - `"thinking-display-updates-2026-08-18"`

  - `"mid-conversation-output-config-2026-07-01"`

  - `"thinking-binding-controls-2026-08-01"`

  - `"mid-conversation-system-clear-at-2026-08-21"`

  - `"compact-2026-09-04"`

  - `"inline-tools-2026-09-15"`

  - `"mcp-client-2026-09-15"`

  - `"ce-plugins-2026-09-01"`

  - `"spend-limit-reads-2026-09-26"`

  - `"telemetry-destinations-2026-08-11"`

  - `"webhooks-2026-10-07"`

  - `"admin-user-sign-out-2026-10-08"`

  - `"message-threads-2026-08-12"`

  - `"analytics-usage-cost-2026-08-24"`

  - `"experimental-claude-tag-2026-10-21"`

  - `"admin-ip-allowlist-2026-10-22"`

  - `"ce-claude-code-managed-settings-2026-10-06"`

  - `"ce-connectors-2026-09-16"`

  - `"ce-project-tags-2026-10-09"`

  - `"efs-2026-10-01"`

  - `"google-managed-data-controls-2026-09-01"`

  - `"mcp-client-2026-11-21"`

  - `"platform-efs-attestation-2026-11-05"`

  - `"resumption-2026-10-08"`

  - `"thinking-display-titles-2026-12-01"`

  - `"user-profiles-billing-2026-10-01"`

#### Returns

- `data: array of BetaClaudeTagBundleTarget`

  Bundle Targets on this page, newest first.

  - `BetaClaudeTagSlackChannelBundleTarget object`

    One Bundle attached to one Slack channel. The Bundle can be used in that channel only.

    - `type: "slack_channel"`

    - `id: string`

      The Bundle Target's identifier. Starts with `btgt_`. No two Bundle Targets have the same one, and the same Bundle and target always give the same one, also after a detach and a new attach. It is opaque.

    - `created_at: string`

      Time the Bundle was attached.

      format: date-time

    - `slack_channel_id: string`

      The identifier of the Slack channel the Bundle is attached to, starting with `slch_`. It is the channel object's `id`, not Slack's `channel_id`.

  - `BetaClaudeTagSlackWorkspaceBundleTarget object`

    One Bundle attached to one Slack workspace. The Bundle can be used in the workspace and in every channel in it.

    - `type: "slack_workspace"`

    - `id: string`

      The Bundle Target's identifier. Starts with `btgt_`. No two Bundle Targets have the same one, and the same Bundle and target always give the same one, also after a detach and a new attach. It is opaque.

    - `created_at: string`

      Time the Bundle was attached.

      format: date-time

    - `slack_workspace_id: string`

      The identifier of the Slack workspace the Bundle is attached to, starting with `slws_`.

- `next_page: string or null`

  Cursor for the next page. Null on the last page.

#### Errors

Any method can also return the general [HTTP errors](https://platform.claude.com/docs/en/api/errors?sdk=http).

Each code below is the value of `error.details.error_code` in the response body.

- `api_key_scope_missing` (HTTP status 403)

  The API key lacks the scope the request needs: `read:claude_tag` for a read, `write:claude_tag` for a change.

- `claude_tag_writes_not_enabled` (HTTP status 403)

  Changes through the Claude Tag API are not enabled for the organization.

- `compliance_configuration_restricted` (HTTP status 403)

  The organization's compliance configuration does not let Claude Tag store anything new.

- `organization_level_scoped_api_key_required` (HTTP status 403)

  The credential is not a scoped API key that is bound at the organization level.

#### Example

```bash
curl https://api.anthropic.com/v1/organizations/claude_tag/bundles/$BUNDLE_ID/targets \
    -H 'anthropic-version: 2026-10-21' \
    -H 'anthropic-beta: experimental-claude-tag-2026-10-21' \
    -H "Authorization: Bearer $ANTHROPIC_API_KEY"
```

##### Response (200)

```json
{
  "data": [
    {
      "id": "id",
      "created_at": "2019-12-27T18:11:19.117Z",
      "slack_channel_id": "slack_channel_id",
      "type": "slack_channel"
    }
  ],
  "next_page": "next_page"
}
```

### Attach Bundle

**POST** `/v1/organizations/claude_tag/bundles/{bundle_id}/targets`

Attach a Bundle to a Slack channel or a Slack workspace. A Bundle attached to a workspace can be used in the workspace and in every channel in it. Attaching a Bundle to a channel or workspace it is already attached to returns the existing Bundle Target. The channel or workspace must be set up: attaching never sets a channel up. A group direct message takes no Bundle and returns 400.

#### Path parameters

- `bundle_id: string`

  The Bundle's identifier, starting with `capp_`.

#### Headers

- `"anthropic-version": optional string`

  The version of the Claude API you want to use.

  Read more about versioning and our version history [here](https://platform.claude.com/docs/en/api/versioning?sdk=http).

- `"anthropic-beta": optional array of AnthropicBeta`

  This endpoint is in beta: requests must send `experimental-claude-tag-2026-10-21` in this header.

  - `string`

  - `"computer-use-2024-10-22"`

  - `"computer-use-2025-01-24"`

  - `"output-128k-2025-02-19"`

  - `"mcp-client-2025-04-04"`

  - `"mcp-client-2025-11-20"`

  - `"dev-full-thinking-2025-05-14"`

  - `"interleaved-thinking-2025-05-14"`

  - `"code-execution-2025-05-22"`

  - `"context-1m-2025-08-07"`

  - `"context-management-2025-06-27"`

  - `"model-context-window-exceeded-2025-08-26"`

  - `"fast-mode-2026-02-01"`

  - `"output-300k-2026-03-24"`

  - `"user-profiles-2026-03-24"`

  - `"user-profiles-2026-08-18"`

  - `"user-profiles-2026-09-04"`

  - `"advisor-tool-2026-03-01"`

  - `"managed-agents-2026-04-01"`

  - `"dreaming-2026-04-21"`

  - `"thinking-token-count-2026-05-13"`

  - `"server-side-fallback-2026-06-01"`

  - `"server-side-fallback-2026-07-01"`

  - `"fallback-credit-2026-06-01"`

  - `"fallback-credit-2026-07-01"`

  - `"agent-memory-2026-07-22"`

  - `"mid-conversation-tool-changes-2026-07-01"`

  - `"compact-2026-01-12"`

  - `"computer-use-2025-11-24"`

  - `"mcp-tunnels-2026-06-22"`

  - `"structured-outputs-2025-11-13"`

  - `"task-budgets-2026-03-13"`

  - `"thinking-display-updates-2026-08-18"`

  - `"mid-conversation-output-config-2026-07-01"`

  - `"thinking-binding-controls-2026-08-01"`

  - `"mid-conversation-system-clear-at-2026-08-21"`

  - `"compact-2026-09-04"`

  - `"inline-tools-2026-09-15"`

  - `"mcp-client-2026-09-15"`

  - `"ce-plugins-2026-09-01"`

  - `"spend-limit-reads-2026-09-26"`

  - `"telemetry-destinations-2026-08-11"`

  - `"webhooks-2026-10-07"`

  - `"admin-user-sign-out-2026-10-08"`

  - `"message-threads-2026-08-12"`

  - `"analytics-usage-cost-2026-08-24"`

  - `"experimental-claude-tag-2026-10-21"`

  - `"admin-ip-allowlist-2026-10-22"`

  - `"ce-claude-code-managed-settings-2026-10-06"`

  - `"ce-connectors-2026-09-16"`

  - `"ce-project-tags-2026-10-09"`

  - `"efs-2026-10-01"`

  - `"google-managed-data-controls-2026-09-01"`

  - `"mcp-client-2026-11-21"`

  - `"platform-efs-attestation-2026-11-05"`

  - `"resumption-2026-10-08"`

  - `"thinking-display-titles-2026-12-01"`

  - `"user-profiles-billing-2026-10-01"`

#### Body parameters

- `target: BetaClaudeTagBundleTargetCreate`

  - `BetaClaudeTagSlackChannelBundleTargetCreate object`

    Attach the Bundle to a Slack channel.

    - `type: "slack_channel"`

    - `slack_channel_id: string`

      The identifier of the Slack channel to attach the Bundle to, starting with `slch_`. It is the channel object's `id`, not Slack's `channel_id`.

      minLength: 8, maxLength: 64

  - `BetaClaudeTagSlackWorkspaceBundleTargetCreate object`

    Attach the Bundle to a Slack workspace.

    - `type: "slack_workspace"`

    - `slack_workspace_id: string`

      The identifier of the Slack workspace to attach the Bundle to, starting with `slws_`.

      minLength: 8, maxLength: 64

#### Returns

- `BetaClaudeTagBundleTarget = BetaClaudeTagSlackChannelBundleTarget or BetaClaudeTagSlackWorkspaceBundleTarget`

  One Bundle attached to one Slack channel or one Slack workspace. More types of target can be added.

  - `BetaClaudeTagSlackChannelBundleTarget object`

    One Bundle attached to one Slack channel. The Bundle can be used in that channel only.

    - `type: "slack_channel"`

    - `id: string`

      The Bundle Target's identifier. Starts with `btgt_`. No two Bundle Targets have the same one, and the same Bundle and target always give the same one, also after a detach and a new attach. It is opaque.

    - `created_at: string`

      Time the Bundle was attached.

      format: date-time

    - `slack_channel_id: string`

      The identifier of the Slack channel the Bundle is attached to, starting with `slch_`. It is the channel object's `id`, not Slack's `channel_id`.

  - `BetaClaudeTagSlackWorkspaceBundleTarget object`

    One Bundle attached to one Slack workspace. The Bundle can be used in the workspace and in every channel in it.

    - `type: "slack_workspace"`

    - `id: string`

      The Bundle Target's identifier. Starts with `btgt_`. No two Bundle Targets have the same one, and the same Bundle and target always give the same one, also after a detach and a new attach. It is opaque.

    - `created_at: string`

      Time the Bundle was attached.

      format: date-time

    - `slack_workspace_id: string`

      The identifier of the Slack workspace the Bundle is attached to, starting with `slws_`.

#### Errors

Any method can also return the general [HTTP errors](https://platform.claude.com/docs/en/api/errors?sdk=http).

Each code below is the value of `error.details.error_code` in the response body.

- `api_key_scope_missing` (HTTP status 403)

  The API key lacks the scope the request needs: `read:claude_tag` for a read, `write:claude_tag` for a change.

- `claude_tag_writes_not_enabled` (HTTP status 403)

  Changes through the Claude Tag API are not enabled for the organization.

- `compliance_configuration_restricted` (HTTP status 403)

  The organization's compliance configuration does not let Claude Tag store anything new.

- `organization_level_scoped_api_key_required` (HTTP status 403)

  The credential is not a scoped API key that is bound at the organization level.

#### Example

```bash
curl https://api.anthropic.com/v1/organizations/claude_tag/bundles/$BUNDLE_ID/targets \
    -H 'Content-Type: application/json' \
    -H 'anthropic-version: 2026-10-21' \
    -H 'anthropic-beta: experimental-claude-tag-2026-10-21' \
    -H "Authorization: Bearer $ANTHROPIC_API_KEY" \
    -d '{
          "slack_channel_id": "slch_01SvpyRQK3nN6eH9uhRA7n1q",
          "type": "slack_channel"
        }'
```

##### Response (200)

```json
{
  "id": "id",
  "created_at": "2019-12-27T18:11:19.117Z",
  "slack_channel_id": "slack_channel_id",
  "type": "slack_channel"
}
```

### Get Bundle Target

**GET** `/v1/organizations/claude_tag/bundles/{bundle_id}/targets/{target_id}`

Get one Bundle Target. Returns 404 when `target_id` is the identifier of another Bundle's Bundle Target, or the Bundle Target was detached.

#### Path parameters

- `bundle_id: string`

  The Bundle's identifier, starting with `capp_`.

- `target_id: string`

  The Bundle Target's identifier, starting with `btgt_`. Attach Bundle and List Bundle Targets return it. It is never the identifier of the channel or workspace.

#### Headers

- `"anthropic-version": optional string`

  The version of the Claude API you want to use.

  Read more about versioning and our version history [here](https://platform.claude.com/docs/en/api/versioning?sdk=http).

- `"anthropic-beta": optional array of AnthropicBeta`

  This endpoint is in beta: requests must send `experimental-claude-tag-2026-10-21` in this header.

  - `string`

  - `"computer-use-2024-10-22"`

  - `"computer-use-2025-01-24"`

  - `"output-128k-2025-02-19"`

  - `"mcp-client-2025-04-04"`

  - `"mcp-client-2025-11-20"`

  - `"dev-full-thinking-2025-05-14"`

  - `"interleaved-thinking-2025-05-14"`

  - `"code-execution-2025-05-22"`

  - `"context-1m-2025-08-07"`

  - `"context-management-2025-06-27"`

  - `"model-context-window-exceeded-2025-08-26"`

  - `"fast-mode-2026-02-01"`

  - `"output-300k-2026-03-24"`

  - `"user-profiles-2026-03-24"`

  - `"user-profiles-2026-08-18"`

  - `"user-profiles-2026-09-04"`

  - `"advisor-tool-2026-03-01"`

  - `"managed-agents-2026-04-01"`

  - `"dreaming-2026-04-21"`

  - `"thinking-token-count-2026-05-13"`

  - `"server-side-fallback-2026-06-01"`

  - `"server-side-fallback-2026-07-01"`

  - `"fallback-credit-2026-06-01"`

  - `"fallback-credit-2026-07-01"`

  - `"agent-memory-2026-07-22"`

  - `"mid-conversation-tool-changes-2026-07-01"`

  - `"compact-2026-01-12"`

  - `"computer-use-2025-11-24"`

  - `"mcp-tunnels-2026-06-22"`

  - `"structured-outputs-2025-11-13"`

  - `"task-budgets-2026-03-13"`

  - `"thinking-display-updates-2026-08-18"`

  - `"mid-conversation-output-config-2026-07-01"`

  - `"thinking-binding-controls-2026-08-01"`

  - `"mid-conversation-system-clear-at-2026-08-21"`

  - `"compact-2026-09-04"`

  - `"inline-tools-2026-09-15"`

  - `"mcp-client-2026-09-15"`

  - `"ce-plugins-2026-09-01"`

  - `"spend-limit-reads-2026-09-26"`

  - `"telemetry-destinations-2026-08-11"`

  - `"webhooks-2026-10-07"`

  - `"admin-user-sign-out-2026-10-08"`

  - `"message-threads-2026-08-12"`

  - `"analytics-usage-cost-2026-08-24"`

  - `"experimental-claude-tag-2026-10-21"`

  - `"admin-ip-allowlist-2026-10-22"`

  - `"ce-claude-code-managed-settings-2026-10-06"`

  - `"ce-connectors-2026-09-16"`

  - `"ce-project-tags-2026-10-09"`

  - `"efs-2026-10-01"`

  - `"google-managed-data-controls-2026-09-01"`

  - `"mcp-client-2026-11-21"`

  - `"platform-efs-attestation-2026-11-05"`

  - `"resumption-2026-10-08"`

  - `"thinking-display-titles-2026-12-01"`

  - `"user-profiles-billing-2026-10-01"`

#### Returns

- `BetaClaudeTagBundleTarget = BetaClaudeTagSlackChannelBundleTarget or BetaClaudeTagSlackWorkspaceBundleTarget`

  One Bundle attached to one Slack channel or one Slack workspace. More types of target can be added.

  - `BetaClaudeTagSlackChannelBundleTarget object`

    One Bundle attached to one Slack channel. The Bundle can be used in that channel only.

    - `type: "slack_channel"`

    - `id: string`

      The Bundle Target's identifier. Starts with `btgt_`. No two Bundle Targets have the same one, and the same Bundle and target always give the same one, also after a detach and a new attach. It is opaque.

    - `created_at: string`

      Time the Bundle was attached.

      format: date-time

    - `slack_channel_id: string`

      The identifier of the Slack channel the Bundle is attached to, starting with `slch_`. It is the channel object's `id`, not Slack's `channel_id`.

  - `BetaClaudeTagSlackWorkspaceBundleTarget object`

    One Bundle attached to one Slack workspace. The Bundle can be used in the workspace and in every channel in it.

    - `type: "slack_workspace"`

    - `id: string`

      The Bundle Target's identifier. Starts with `btgt_`. No two Bundle Targets have the same one, and the same Bundle and target always give the same one, also after a detach and a new attach. It is opaque.

    - `created_at: string`

      Time the Bundle was attached.

      format: date-time

    - `slack_workspace_id: string`

      The identifier of the Slack workspace the Bundle is attached to, starting with `slws_`.

#### Errors

Any method can also return the general [HTTP errors](https://platform.claude.com/docs/en/api/errors?sdk=http).

Each code below is the value of `error.details.error_code` in the response body.

- `api_key_scope_missing` (HTTP status 403)

  The API key lacks the scope the request needs: `read:claude_tag` for a read, `write:claude_tag` for a change.

- `claude_tag_writes_not_enabled` (HTTP status 403)

  Changes through the Claude Tag API are not enabled for the organization.

- `compliance_configuration_restricted` (HTTP status 403)

  The organization's compliance configuration does not let Claude Tag store anything new.

- `organization_level_scoped_api_key_required` (HTTP status 403)

  The credential is not a scoped API key that is bound at the organization level.

#### Example

```bash
curl https://api.anthropic.com/v1/organizations/claude_tag/bundles/$BUNDLE_ID/targets/$TARGET_ID \
    -H 'anthropic-version: 2026-10-21' \
    -H 'anthropic-beta: experimental-claude-tag-2026-10-21' \
    -H "Authorization: Bearer $ANTHROPIC_API_KEY"
```

##### Response (200)

```json
{
  "id": "id",
  "created_at": "2019-12-27T18:11:19.117Z",
  "slack_channel_id": "slack_channel_id",
  "type": "slack_channel"
}
```

### Detach Bundle

**DELETE** `/v1/organizations/claude_tag/bundles/{bundle_id}/targets/{target_id}`

Detach a Bundle from a Slack channel or a Slack workspace. A repeated detach returns 404.

#### Path parameters

- `bundle_id: string`

  The Bundle's identifier, starting with `capp_`.

- `target_id: string`

  The Bundle Target's identifier, starting with `btgt_`. Attach Bundle and List Bundle Targets return it. It is never the identifier of the channel or workspace.

#### Headers

- `"anthropic-version": optional string`

  The version of the Claude API you want to use.

  Read more about versioning and our version history [here](https://platform.claude.com/docs/en/api/versioning?sdk=http).

- `"anthropic-beta": optional array of AnthropicBeta`

  This endpoint is in beta: requests must send `experimental-claude-tag-2026-10-21` in this header.

  - `string`

  - `"computer-use-2024-10-22"`

  - `"computer-use-2025-01-24"`

  - `"output-128k-2025-02-19"`

  - `"mcp-client-2025-04-04"`

  - `"mcp-client-2025-11-20"`

  - `"dev-full-thinking-2025-05-14"`

  - `"interleaved-thinking-2025-05-14"`

  - `"code-execution-2025-05-22"`

  - `"context-1m-2025-08-07"`

  - `"context-management-2025-06-27"`

  - `"model-context-window-exceeded-2025-08-26"`

  - `"fast-mode-2026-02-01"`

  - `"output-300k-2026-03-24"`

  - `"user-profiles-2026-03-24"`

  - `"user-profiles-2026-08-18"`

  - `"user-profiles-2026-09-04"`

  - `"advisor-tool-2026-03-01"`

  - `"managed-agents-2026-04-01"`

  - `"dreaming-2026-04-21"`

  - `"thinking-token-count-2026-05-13"`

  - `"server-side-fallback-2026-06-01"`

  - `"server-side-fallback-2026-07-01"`

  - `"fallback-credit-2026-06-01"`

  - `"fallback-credit-2026-07-01"`

  - `"agent-memory-2026-07-22"`

  - `"mid-conversation-tool-changes-2026-07-01"`

  - `"compact-2026-01-12"`

  - `"computer-use-2025-11-24"`

  - `"mcp-tunnels-2026-06-22"`

  - `"structured-outputs-2025-11-13"`

  - `"task-budgets-2026-03-13"`

  - `"thinking-display-updates-2026-08-18"`

  - `"mid-conversation-output-config-2026-07-01"`

  - `"thinking-binding-controls-2026-08-01"`

  - `"mid-conversation-system-clear-at-2026-08-21"`

  - `"compact-2026-09-04"`

  - `"inline-tools-2026-09-15"`

  - `"mcp-client-2026-09-15"`

  - `"ce-plugins-2026-09-01"`

  - `"spend-limit-reads-2026-09-26"`

  - `"telemetry-destinations-2026-08-11"`

  - `"webhooks-2026-10-07"`

  - `"admin-user-sign-out-2026-10-08"`

  - `"message-threads-2026-08-12"`

  - `"analytics-usage-cost-2026-08-24"`

  - `"experimental-claude-tag-2026-10-21"`

  - `"admin-ip-allowlist-2026-10-22"`

  - `"ce-claude-code-managed-settings-2026-10-06"`

  - `"ce-connectors-2026-09-16"`

  - `"ce-project-tags-2026-10-09"`

  - `"efs-2026-10-01"`

  - `"google-managed-data-controls-2026-09-01"`

  - `"mcp-client-2026-11-21"`

  - `"platform-efs-attestation-2026-11-05"`

  - `"resumption-2026-10-08"`

  - `"thinking-display-titles-2026-12-01"`

  - `"user-profiles-billing-2026-10-01"`

#### Returns

- `BetaClaudeTagDeletedBundleTarget object`

  Confirms that a Bundle was detached.

  - `type: "bundle_target_deleted"`

  - `bundle_target_id: string`

    The identifier the Bundle Target had.

  - `id: string`

    **Deprecated**: Use `bundle_target_id` instead. It always has the same value as `id`.

    The identifier the Bundle Target had.

#### Errors

Any method can also return the general [HTTP errors](https://platform.claude.com/docs/en/api/errors?sdk=http).

Each code below is the value of `error.details.error_code` in the response body.

- `api_key_scope_missing` (HTTP status 403)

  The API key lacks the scope the request needs: `read:claude_tag` for a read, `write:claude_tag` for a change.

- `claude_tag_writes_not_enabled` (HTTP status 403)

  Changes through the Claude Tag API are not enabled for the organization.

- `compliance_configuration_restricted` (HTTP status 403)

  The organization's compliance configuration does not let Claude Tag store anything new.

- `organization_level_scoped_api_key_required` (HTTP status 403)

  The credential is not a scoped API key that is bound at the organization level.

#### Example

```bash
curl https://api.anthropic.com/v1/organizations/claude_tag/bundles/$BUNDLE_ID/targets/$TARGET_ID \
    -X DELETE \
    -H 'anthropic-version: 2026-10-21' \
    -H 'anthropic-beta: experimental-claude-tag-2026-10-21' \
    -H "Authorization: Bearer $ANTHROPIC_API_KEY"
```

##### Response (200)

```json
{
  "id": "id",
  "bundle_target_id": "bundle_target_id",
  "type": "bundle_target_deleted"
}
```