---
title: Compliance
url: https://platform.claude.com/docs/en/api/beta/compliance
---

# Compliance

## Compliance › Review › Cases

### List Review Cases

**GET** `/v1/compliance/review/cases`

List the review cases of every organization that the API key can reach, newest first by default. Both open and closed cases are returned unless `status` is set.

To sync, store the largest `updated_at` you have read, and send it as the at-or-after filter on `updated_at`, sorted by `updated_at` ascending. That finds new cases, newly closed cases, and cases with a new notice. Read every page, match results by `id`, and store the new largest value after the last page.

A request with the `anthropic-user-profile-id` header and no `user_profile_id` parameter returns a 400 error.

An Admin API key with the `read:compliance_review_cases` scope can call this endpoint.

#### Query parameters

- `"created_at[gt]": optional string`

  Return only cases whose `created_at` is after this time.

  format: date-time

- `"created_at[gte]": optional string`

  Return only cases whose `created_at` is at or after this time.

  format: date-time

- `"created_at[lt]": optional string`

  Return only cases whose `created_at` is before this time.

  format: date-time

- `"created_at[lte]": optional string`

  Return only cases whose `created_at` is at or before this time.

  format: date-time

- `limit: optional number`

  Number of cases to return per page, between 1 and 100. Defaults to 20.

  format: int32

- `order: optional BetaComplianceReviewOrder`

  Sort direction, by `order_by` and then by `id`. Defaults to `desc`.

  - `"asc"`

    Oldest first.

  - `"desc"`

    Newest first.

- `order_by: optional BetaComplianceReviewCaseOrderBy`

  The field to sort by. Defaults to `created_at`.

  - `"created_at"`

    Sort by when Anthropic sent the case.

  - `"updated_at"`

    Sort by when the case last changed.

- `page: optional string`

  Opaque cursor from a previous response's `next_page`. Leave it out to get the first page. A cursor works only with the filters and sort order of the request that returned it.

- `status: optional BetaComplianceReviewCaseStatusFilter`

  Return only cases with this status. Leave it out to get both open and closed cases.

  - `"open"`

    Cases that Anthropic is waiting for a response to.

  - `"closed"`

    Cases that Anthropic has stopped waiting on.

- `"updated_at[gt]": optional string`

  Return only cases whose `updated_at` is after this time.

  format: date-time

- `"updated_at[gte]": optional string`

  Return cases whose `updated_at` is at or after this time. Cases slightly older than this time are also returned, so that a sync misses no change.

  format: date-time

- `"updated_at[lt]": optional string`

  Return only cases whose `updated_at` is before this time.

  format: date-time

- `"updated_at[lte]": optional string`

  Return only cases whose `updated_at` is at or before this time.

  format: date-time

- `user_profile_id: optional string`

  Return only cases where a message's `user_profile_id` is this ID, including cases that also have messages of other user profiles. A case stops matching once its messages' `user_profile_id` is null. An ID that matches no reachable case returns no cases. A request that sends the `anthropic-user-profile-id` header without this parameter returns a 400 error.

#### Headers

- `"anthropic-version": optional string`

  The version of the Claude API you want to use.

  Read more about versioning and our version history [here](https://platform.claude.com/docs/en/api/versioning?sdk=http).

- `"anthropic-beta": optional array of AnthropicBeta`

  Optional header to specify the beta version(s) you want to use.

  - `string`

  - `"computer-use-2024-10-22"`

  - `"computer-use-2025-01-24"`

  - `"output-128k-2025-02-19"`

  - `"mcp-client-2025-04-04"`

  - `"mcp-client-2025-11-20"`

  - `"dev-full-thinking-2025-05-14"`

  - `"interleaved-thinking-2025-05-14"`

  - `"code-execution-2025-05-22"`

  - `"context-1m-2025-08-07"`

  - `"context-management-2025-06-27"`

  - `"model-context-window-exceeded-2025-08-26"`

  - `"fast-mode-2026-02-01"`

  - `"output-300k-2026-03-24"`

  - `"user-profiles-2026-03-24"`

  - `"user-profiles-2026-08-18"`

  - `"user-profiles-2026-09-04"`

  - `"advisor-tool-2026-03-01"`

  - `"managed-agents-2026-04-01"`

  - `"dreaming-2026-04-21"`

  - `"thinking-token-count-2026-05-13"`

  - `"server-side-fallback-2026-06-01"`

  - `"server-side-fallback-2026-07-01"`

  - `"fallback-credit-2026-06-01"`

  - `"fallback-credit-2026-07-01"`

  - `"agent-memory-2026-07-22"`

  - `"mid-conversation-tool-changes-2026-07-01"`

  - `"compact-2026-01-12"`

  - `"computer-use-2025-11-24"`

  - `"mcp-tunnels-2026-06-22"`

  - `"structured-outputs-2025-11-13"`

  - `"task-budgets-2026-03-13"`

  - `"thinking-display-updates-2026-08-18"`

  - `"mid-conversation-output-config-2026-07-01"`

  - `"thinking-binding-controls-2026-08-01"`

  - `"mid-conversation-system-clear-at-2026-08-21"`

  - `"compact-2026-09-04"`

  - `"inline-tools-2026-09-15"`

  - `"mcp-client-2026-09-15"`

  - `"ce-plugins-2026-09-01"`

  - `"spend-limit-reads-2026-09-26"`

  - `"telemetry-destinations-2026-08-11"`

  - `"webhooks-2026-10-07"`

  - `"admin-user-sign-out-2026-10-08"`

  - `"message-threads-2026-08-12"`

  - `"analytics-usage-cost-2026-08-24"`

  - `"experimental-claude-tag-2026-10-21"`

  - `"admin-ip-allowlist-2026-10-22"`

  - `"ce-claude-code-managed-settings-2026-10-06"`

  - `"ce-connectors-2026-09-16"`

  - `"ce-project-tags-2026-10-09"`

  - `"efs-2026-10-01"`

  - `"google-managed-data-controls-2026-09-01"`

  - `"mcp-client-2026-11-21"`

  - `"platform-efs-attestation-2026-11-05"`

  - `"resumption-2026-10-08"`

  - `"thinking-display-titles-2026-12-01"`

  - `"user-profiles-billing-2026-10-01"`

#### Returns

- `data: array of BetaComplianceReviewCase`

  The cases on this page.

  - `type: "compliance_review_case"`

    The object type, always `compliance_review_case`.

  - `id: string`

    The unique ID of the case (`rvc_...`).

  - `created_at: string`

    When Anthropic sent the case. The time you have to respond starts here.

    format: date-time

  - `enforcement_actions: array of BetaComplianceReviewCaseAction`

    The enforcement actions that Anthropic recorded on the case, oldest first. Anthropic can add actions after sending the case. An action will stay in the list even if Anthropic lifts it.

    - `BetaComplianceReviewRefusalAction object`

      At least one listed message ended in a refusal.

      - `type: "refusal"`

    - `BetaComplianceReviewWarningLetterAction object`

      Anthropic emailed the organization a warning.

      - `type: "warning_letter"`

    - `BetaComplianceReviewOrganizationBannedAction object`

      Anthropic suspended the whole organization.

      - `type: "organization_banned"`

  - `organization_id: string`

    The UUID of the organization that sent the flagged messages, which the case belongs to.

  - `policy_categories: array of BetaComplianceReviewPolicyCategory`

    Anthropic's labels for why the messages were flagged, such as `cyber` or `fraud`. There is at least one. New values can appear, so accept a value that you don't know.

    - `"cyber"`

    - `"bio"`

    - `"chem"`

    - `"radnuc"`

    - `"cgw"`

    - `"mgw"`

    - `"io"`

    - `"fraud"`

    - `"violent_extremism"`

    - `"surveillance"`

    - `"human_exploitation"`

    - `"self_harm"`

    - `"adult_content"`

    - `"reasoning_extraction"`

    - `"frontier_llm"`

    - `"compromised_key"`

    - `"benign"`

    - `"other"`

    - `"undetermined"`

  - `status: BetaComplianceReviewCaseStatus`

    Whether Anthropic is still waiting for a response.

    - `BetaComplianceReviewCaseOpen object`

      Anthropic is waiting for a response to the case.

      - `type: "open"`

    - `BetaComplianceReviewCaseClosed object`

      Anthropic has stopped waiting for a response. A closed case stays closed.

      - `type: "closed"`

      - `reason: BetaComplianceReviewCaseCloseReason`

        Why the case closed. It doesn't change afterwards.

        - `type: "responded" or "window_ended" or "ended_by_anthropic"`

          `responded` means that Anthropic recorded a response. `window_ended` means that the time to respond ended with no response. `ended_by_anthropic` means that Anthropic ended the case before that time was over. New values can appear, so accept a value that you don't know.

          - `"responded"`

          - `"window_ended"`

          - `"ended_by_anthropic"`

  - `transcripts: array of BetaComplianceReviewTranscript`

    The flagged messages. There is at least one, and the list isn't paginated.

    - `item_id: string`

      The ID of the flagged message.

    - `user_profile_id: string or null`

      The ID of the user profile that the message belongs to. Null when the message belongs to none, or when the profile can no longer be looked up.

  - `updated_at: string`

    When the case last changed. It changes when Anthropic sends the case, when the case closes, and when Anthropic sends a notice about the case.

    format: date-time

  - `workspace_id: string or null`

    The ID of the workspace that sent the flagged messages (`wrkspc_...`). Null when the messages have no workspace, and it can be null for the default workspace.

  - `enforcement_action: BetaComplianceReviewEnforcementAction or null`

    **Deprecated**: Use `enforcement_actions` instead. It also lists warnings and bans.

    The case's refusal. Null when no refusal applied to the case. This field never has another type.

    - `BetaComplianceReviewRefusalAction object`

      At least one listed message ended in a refusal.

- `next_page: string or null`

  Cursor for the next page. Null on the last page. A page can be short or empty while this is set.

#### Example

```bash
curl https://api.anthropic.com/v1/compliance/review/cases \
    -H 'anthropic-version: 2026-10-21' \
    -H "Authorization: Bearer $ANTHROPIC_API_KEY"
```

##### Response (200)

```json
{
  "data": [
    {
      "id": "id",
      "created_at": "2019-12-27T18:11:19.117Z",
      "enforcement_action": {
        "type": "refusal"
      },
      "enforcement_actions": [
        {
          "type": "refusal"
        }
      ],
      "organization_id": "organization_id",
      "policy_categories": [
        "cyber"
      ],
      "status": {
        "type": "open"
      },
      "transcripts": [
        {
          "item_id": "item_id",
          "user_profile_id": "user_profile_id"
        }
      ],
      "type": "compliance_review_case",
      "updated_at": "2019-12-27T18:11:19.117Z",
      "workspace_id": "workspace_id"
    }
  ],
  "next_page": "next_page"
}
```

#### Example (Claude Platform on AWS)

```bash
curl https://aws-external-anthropic.$AWS_REGION.api.aws/v1/compliance/review/cases \
    -H 'anthropic-version: 2026-10-21' \
    --aws-sigv4 "aws:amz:$AWS_REGION:aws-external-anthropic" \
    --user "$AWS_ACCESS_KEY_ID:$AWS_SECRET_ACCESS_KEY" \
    -H "x-amz-security-token: $AWS_SESSION_TOKEN" \
    -H "anthropic-workspace-id: $ANTHROPIC_AWS_WORKSPACE_ID"
```

#### Example (Google Cloud, Anthropic managed)

```bash
curl https://claude.googleapis.com/v1/projects/$ANTHROPIC_GOOGLE_CLOUD_PROJECT/locations/global/claudeOrganization/invoke/v1/compliance/review/cases \
    -H 'anthropic-version: 2026-10-21' \
    -H "Authorization: Bearer $(gcloud auth application-default print-access-token)"
```

### Get Review Case

**GET** `/v1/compliance/review/cases/{case_id}`

Read one review case.

A case that the API key can't reach, or that Anthropic hasn't sent, returns the same 404 as a case that doesn't exist.

An Admin API key with the `read:compliance_review_cases` scope can call this endpoint.

#### Path parameters

- `case_id: string`

  The ID of the case (`rvc_...`).

#### Headers

- `"anthropic-version": optional string`

  The version of the Claude API you want to use.

  Read more about versioning and our version history [here](https://platform.claude.com/docs/en/api/versioning?sdk=http).

- `"anthropic-beta": optional array of AnthropicBeta`

  Optional header to specify the beta version(s) you want to use.

  - `string`

  - `"computer-use-2024-10-22"`

  - `"computer-use-2025-01-24"`

  - `"output-128k-2025-02-19"`

  - `"mcp-client-2025-04-04"`

  - `"mcp-client-2025-11-20"`

  - `"dev-full-thinking-2025-05-14"`

  - `"interleaved-thinking-2025-05-14"`

  - `"code-execution-2025-05-22"`

  - `"context-1m-2025-08-07"`

  - `"context-management-2025-06-27"`

  - `"model-context-window-exceeded-2025-08-26"`

  - `"fast-mode-2026-02-01"`

  - `"output-300k-2026-03-24"`

  - `"user-profiles-2026-03-24"`

  - `"user-profiles-2026-08-18"`

  - `"user-profiles-2026-09-04"`

  - `"advisor-tool-2026-03-01"`

  - `"managed-agents-2026-04-01"`

  - `"dreaming-2026-04-21"`

  - `"thinking-token-count-2026-05-13"`

  - `"server-side-fallback-2026-06-01"`

  - `"server-side-fallback-2026-07-01"`

  - `"fallback-credit-2026-06-01"`

  - `"fallback-credit-2026-07-01"`

  - `"agent-memory-2026-07-22"`

  - `"mid-conversation-tool-changes-2026-07-01"`

  - `"compact-2026-01-12"`

  - `"computer-use-2025-11-24"`

  - `"mcp-tunnels-2026-06-22"`

  - `"structured-outputs-2025-11-13"`

  - `"task-budgets-2026-03-13"`

  - `"thinking-display-updates-2026-08-18"`

  - `"mid-conversation-output-config-2026-07-01"`

  - `"thinking-binding-controls-2026-08-01"`

  - `"mid-conversation-system-clear-at-2026-08-21"`

  - `"compact-2026-09-04"`

  - `"inline-tools-2026-09-15"`

  - `"mcp-client-2026-09-15"`

  - `"ce-plugins-2026-09-01"`

  - `"spend-limit-reads-2026-09-26"`

  - `"telemetry-destinations-2026-08-11"`

  - `"webhooks-2026-10-07"`

  - `"admin-user-sign-out-2026-10-08"`

  - `"message-threads-2026-08-12"`

  - `"analytics-usage-cost-2026-08-24"`

  - `"experimental-claude-tag-2026-10-21"`

  - `"admin-ip-allowlist-2026-10-22"`

  - `"ce-claude-code-managed-settings-2026-10-06"`

  - `"ce-connectors-2026-09-16"`

  - `"ce-project-tags-2026-10-09"`

  - `"efs-2026-10-01"`

  - `"google-managed-data-controls-2026-09-01"`

  - `"mcp-client-2026-11-21"`

  - `"platform-efs-attestation-2026-11-05"`

  - `"resumption-2026-10-08"`

  - `"thinking-display-titles-2026-12-01"`

  - `"user-profiles-billing-2026-10-01"`

#### Returns

- `BetaComplianceReviewCase object`

  A record of an organization's messages that Anthropic flagged and sent to the organization to review. It lists the messages by ID and doesn't include their content.

  - `type: "compliance_review_case"`

    The object type, always `compliance_review_case`.

  - `id: string`

    The unique ID of the case (`rvc_...`).

  - `created_at: string`

    When Anthropic sent the case. The time you have to respond starts here.

    format: date-time

  - `enforcement_actions: array of BetaComplianceReviewCaseAction`

    The enforcement actions that Anthropic recorded on the case, oldest first. Anthropic can add actions after sending the case. An action will stay in the list even if Anthropic lifts it.

    - `BetaComplianceReviewRefusalAction object`

      At least one listed message ended in a refusal.

      - `type: "refusal"`

    - `BetaComplianceReviewWarningLetterAction object`

      Anthropic emailed the organization a warning.

      - `type: "warning_letter"`

    - `BetaComplianceReviewOrganizationBannedAction object`

      Anthropic suspended the whole organization.

      - `type: "organization_banned"`

  - `organization_id: string`

    The UUID of the organization that sent the flagged messages, which the case belongs to.

  - `policy_categories: array of BetaComplianceReviewPolicyCategory`

    Anthropic's labels for why the messages were flagged, such as `cyber` or `fraud`. There is at least one. New values can appear, so accept a value that you don't know.

    - `"cyber"`

    - `"bio"`

    - `"chem"`

    - `"radnuc"`

    - `"cgw"`

    - `"mgw"`

    - `"io"`

    - `"fraud"`

    - `"violent_extremism"`

    - `"surveillance"`

    - `"human_exploitation"`

    - `"self_harm"`

    - `"adult_content"`

    - `"reasoning_extraction"`

    - `"frontier_llm"`

    - `"compromised_key"`

    - `"benign"`

    - `"other"`

    - `"undetermined"`

  - `status: BetaComplianceReviewCaseStatus`

    Whether Anthropic is still waiting for a response.

    - `BetaComplianceReviewCaseOpen object`

      Anthropic is waiting for a response to the case.

      - `type: "open"`

    - `BetaComplianceReviewCaseClosed object`

      Anthropic has stopped waiting for a response. A closed case stays closed.

      - `type: "closed"`

      - `reason: BetaComplianceReviewCaseCloseReason`

        Why the case closed. It doesn't change afterwards.

        - `type: "responded" or "window_ended" or "ended_by_anthropic"`

          `responded` means that Anthropic recorded a response. `window_ended` means that the time to respond ended with no response. `ended_by_anthropic` means that Anthropic ended the case before that time was over. New values can appear, so accept a value that you don't know.

          - `"responded"`

          - `"window_ended"`

          - `"ended_by_anthropic"`

  - `transcripts: array of BetaComplianceReviewTranscript`

    The flagged messages. There is at least one, and the list isn't paginated.

    - `item_id: string`

      The ID of the flagged message.

    - `user_profile_id: string or null`

      The ID of the user profile that the message belongs to. Null when the message belongs to none, or when the profile can no longer be looked up.

  - `updated_at: string`

    When the case last changed. It changes when Anthropic sends the case, when the case closes, and when Anthropic sends a notice about the case.

    format: date-time

  - `workspace_id: string or null`

    The ID of the workspace that sent the flagged messages (`wrkspc_...`). Null when the messages have no workspace, and it can be null for the default workspace.

  - `enforcement_action: BetaComplianceReviewEnforcementAction or null`

    **Deprecated**: Use `enforcement_actions` instead. It also lists warnings and bans.

    The case's refusal. Null when no refusal applied to the case. This field never has another type.

    - `BetaComplianceReviewRefusalAction object`

      At least one listed message ended in a refusal.

#### Example

```bash
curl https://api.anthropic.com/v1/compliance/review/cases/$CASE_ID \
    -H 'anthropic-version: 2026-10-21' \
    -H "Authorization: Bearer $ANTHROPIC_API_KEY"
```

##### Response (200)

```json
{
  "id": "id",
  "created_at": "2019-12-27T18:11:19.117Z",
  "enforcement_action": {
    "type": "refusal"
  },
  "enforcement_actions": [
    {
      "type": "refusal"
    }
  ],
  "organization_id": "organization_id",
  "policy_categories": [
    "cyber"
  ],
  "status": {
    "type": "open"
  },
  "transcripts": [
    {
      "item_id": "item_id",
      "user_profile_id": "user_profile_id"
    }
  ],
  "type": "compliance_review_case",
  "updated_at": "2019-12-27T18:11:19.117Z",
  "workspace_id": "workspace_id"
}
```

#### Example (Claude Platform on AWS)

```bash
curl https://aws-external-anthropic.$AWS_REGION.api.aws/v1/compliance/review/cases/$CASE_ID \
    -H 'anthropic-version: 2026-10-21' \
    --aws-sigv4 "aws:amz:$AWS_REGION:aws-external-anthropic" \
    --user "$AWS_ACCESS_KEY_ID:$AWS_SECRET_ACCESS_KEY" \
    -H "x-amz-security-token: $AWS_SESSION_TOKEN" \
    -H "anthropic-workspace-id: $ANTHROPIC_AWS_WORKSPACE_ID"
```

#### Example (Google Cloud, Anthropic managed)

```bash
curl https://claude.googleapis.com/v1/projects/$ANTHROPIC_GOOGLE_CLOUD_PROJECT/locations/global/claudeOrganization/invoke/v1/compliance/review/cases/$CASE_ID \
    -H 'anthropic-version: 2026-10-21' \
    -H "Authorization: Bearer $(gcloud auth application-default print-access-token)"
```

### Respond to Review Case

**POST** `/v1/compliance/review/cases/{case_id}/respond`

Send your conclusion on a review case. A response closes the case, and a closed case can't be reopened.

Only the first response counts. A request is safe to send again: if the closed case has a response with the same field values, in any list order, the API returns 200 and changes nothing. If the closed case has a different response, or none, the API returns a 400 with `case_closed` in `error.details.error_code`.

If your end customer reviews this case instead of you, the API returns a 403 with `case_reviewed_by_end_customer` in `error.details.error_code`.

An Admin API key with the `write:compliance_review_cases` scope can call this endpoint.

#### Path parameters

- `case_id: string`

  The ID of the case (`rvc_...`).

#### Headers

- `"anthropic-version": optional string`

  The version of the Claude API you want to use.

  Read more about versioning and our version history [here](https://platform.claude.com/docs/en/api/versioning?sdk=http).

- `"anthropic-beta": optional array of AnthropicBeta`

  Optional header to specify the beta version(s) you want to use.

  - `string`

  - `"computer-use-2024-10-22"`

  - `"computer-use-2025-01-24"`

  - `"output-128k-2025-02-19"`

  - `"mcp-client-2025-04-04"`

  - `"mcp-client-2025-11-20"`

  - `"dev-full-thinking-2025-05-14"`

  - `"interleaved-thinking-2025-05-14"`

  - `"code-execution-2025-05-22"`

  - `"context-1m-2025-08-07"`

  - `"context-management-2025-06-27"`

  - `"model-context-window-exceeded-2025-08-26"`

  - `"fast-mode-2026-02-01"`

  - `"output-300k-2026-03-24"`

  - `"user-profiles-2026-03-24"`

  - `"user-profiles-2026-08-18"`

  - `"user-profiles-2026-09-04"`

  - `"advisor-tool-2026-03-01"`

  - `"managed-agents-2026-04-01"`

  - `"dreaming-2026-04-21"`

  - `"thinking-token-count-2026-05-13"`

  - `"server-side-fallback-2026-06-01"`

  - `"server-side-fallback-2026-07-01"`

  - `"fallback-credit-2026-06-01"`

  - `"fallback-credit-2026-07-01"`

  - `"agent-memory-2026-07-22"`

  - `"mid-conversation-tool-changes-2026-07-01"`

  - `"compact-2026-01-12"`

  - `"computer-use-2025-11-24"`

  - `"mcp-tunnels-2026-06-22"`

  - `"structured-outputs-2025-11-13"`

  - `"task-budgets-2026-03-13"`

  - `"thinking-display-updates-2026-08-18"`

  - `"mid-conversation-output-config-2026-07-01"`

  - `"thinking-binding-controls-2026-08-01"`

  - `"mid-conversation-system-clear-at-2026-08-21"`

  - `"compact-2026-09-04"`

  - `"inline-tools-2026-09-15"`

  - `"mcp-client-2026-09-15"`

  - `"ce-plugins-2026-09-01"`

  - `"spend-limit-reads-2026-09-26"`

  - `"telemetry-destinations-2026-08-11"`

  - `"webhooks-2026-10-07"`

  - `"admin-user-sign-out-2026-10-08"`

  - `"message-threads-2026-08-12"`

  - `"analytics-usage-cost-2026-08-24"`

  - `"experimental-claude-tag-2026-10-21"`

  - `"admin-ip-allowlist-2026-10-22"`

  - `"ce-claude-code-managed-settings-2026-10-06"`

  - `"ce-connectors-2026-09-16"`

  - `"ce-project-tags-2026-10-09"`

  - `"efs-2026-10-01"`

  - `"google-managed-data-controls-2026-09-01"`

  - `"mcp-client-2026-11-21"`

  - `"platform-efs-attestation-2026-11-05"`

  - `"resumption-2026-10-08"`

  - `"thinking-display-titles-2026-12-01"`

  - `"user-profiles-billing-2026-10-01"`

#### Body parameters

- `determination: BetaComplianceReviewDetermination`

  Your conclusion on the case as a whole. Anthropic doesn't check it against `verdicts`.

  - `"violation"`

    The messages violated a policy.

  - `"no_violation"`

    The messages violated no policy.

- `policy_categories: optional array of BetaComplianceReviewViolatedPolicyCategory`

  The policy categories that you found were violated. Send one to four with `violation`, and none with `no_violation`. They need not match the case's own. Each value is one of `cyber`, `bio`, `chem`, `radnuc` (radiological or nuclear weapons), `cgw` (conventional weapons), `mgw` (military-grade weapons systems), `io` (influence operations), `fraud`, `violent_extremism`, `surveillance`, `human_exploitation`, `self_harm`, `adult_content`, `reasoning_extraction`, `frontier_llm` (use of the model to accelerate frontier AI research and development in restricted ways), `compromised_key` or `other`, and can appear once.

  - `"cyber"`

  - `"bio"`

  - `"chem"`

  - `"radnuc"`

  - `"cgw"`

  - `"mgw"`

  - `"io"`

  - `"fraud"`

  - `"violent_extremism"`

  - `"surveillance"`

  - `"human_exploitation"`

  - `"self_harm"`

  - `"adult_content"`

  - `"reasoning_extraction"`

  - `"frontier_llm"`

  - `"compromised_key"`

  - `"other"`

- `verdicts: optional array of BetaComplianceReviewVerdictParam`

  Your conclusions on individual messages of the case. They need not cover every message, and each `item_id` can appear once.

  - `determination: BetaComplianceReviewDetermination`

    Your conclusion on this message.

  - `item_id: string`

    The `item_id` of one of the case's `transcripts`.

  - `policy_category: optional BetaComplianceReviewViolatedPolicyCategory or null`

    The policy category that this message violated, from the values that the request's `policy_categories` accepts. Optional with `violation`. Leave it out with `no_violation`.

    - `"cyber"`

    - `"bio"`

    - `"chem"`

    - `"radnuc"`

    - `"cgw"`

    - `"mgw"`

    - `"io"`

    - `"fraud"`

    - `"violent_extremism"`

    - `"surveillance"`

    - `"human_exploitation"`

    - `"self_harm"`

    - `"adult_content"`

    - `"reasoning_extraction"`

    - `"frontier_llm"`

    - `"compromised_key"`

    - `"other"`

#### Returns

- `BetaComplianceReviewCase object`

  A record of an organization's messages that Anthropic flagged and sent to the organization to review. It lists the messages by ID and doesn't include their content.

  - `type: "compliance_review_case"`

    The object type, always `compliance_review_case`.

  - `id: string`

    The unique ID of the case (`rvc_...`).

  - `created_at: string`

    When Anthropic sent the case. The time you have to respond starts here.

    format: date-time

  - `enforcement_actions: array of BetaComplianceReviewCaseAction`

    The enforcement actions that Anthropic recorded on the case, oldest first. Anthropic can add actions after sending the case. An action will stay in the list even if Anthropic lifts it.

    - `BetaComplianceReviewRefusalAction object`

      At least one listed message ended in a refusal.

      - `type: "refusal"`

    - `BetaComplianceReviewWarningLetterAction object`

      Anthropic emailed the organization a warning.

      - `type: "warning_letter"`

    - `BetaComplianceReviewOrganizationBannedAction object`

      Anthropic suspended the whole organization.

      - `type: "organization_banned"`

  - `organization_id: string`

    The UUID of the organization that sent the flagged messages, which the case belongs to.

  - `policy_categories: array of BetaComplianceReviewPolicyCategory`

    Anthropic's labels for why the messages were flagged, such as `cyber` or `fraud`. There is at least one. New values can appear, so accept a value that you don't know.

    - `"cyber"`

    - `"bio"`

    - `"chem"`

    - `"radnuc"`

    - `"cgw"`

    - `"mgw"`

    - `"io"`

    - `"fraud"`

    - `"violent_extremism"`

    - `"surveillance"`

    - `"human_exploitation"`

    - `"self_harm"`

    - `"adult_content"`

    - `"reasoning_extraction"`

    - `"frontier_llm"`

    - `"compromised_key"`

    - `"benign"`

    - `"other"`

    - `"undetermined"`

  - `status: BetaComplianceReviewCaseStatus`

    Whether Anthropic is still waiting for a response.

    - `BetaComplianceReviewCaseOpen object`

      Anthropic is waiting for a response to the case.

      - `type: "open"`

    - `BetaComplianceReviewCaseClosed object`

      Anthropic has stopped waiting for a response. A closed case stays closed.

      - `type: "closed"`

      - `reason: BetaComplianceReviewCaseCloseReason`

        Why the case closed. It doesn't change afterwards.

        - `type: "responded" or "window_ended" or "ended_by_anthropic"`

          `responded` means that Anthropic recorded a response. `window_ended` means that the time to respond ended with no response. `ended_by_anthropic` means that Anthropic ended the case before that time was over. New values can appear, so accept a value that you don't know.

          - `"responded"`

          - `"window_ended"`

          - `"ended_by_anthropic"`

  - `transcripts: array of BetaComplianceReviewTranscript`

    The flagged messages. There is at least one, and the list isn't paginated.

    - `item_id: string`

      The ID of the flagged message.

    - `user_profile_id: string or null`

      The ID of the user profile that the message belongs to. Null when the message belongs to none, or when the profile can no longer be looked up.

  - `updated_at: string`

    When the case last changed. It changes when Anthropic sends the case, when the case closes, and when Anthropic sends a notice about the case.

    format: date-time

  - `workspace_id: string or null`

    The ID of the workspace that sent the flagged messages (`wrkspc_...`). Null when the messages have no workspace, and it can be null for the default workspace.

  - `enforcement_action: BetaComplianceReviewEnforcementAction or null`

    **Deprecated**: Use `enforcement_actions` instead. It also lists warnings and bans.

    The case's refusal. Null when no refusal applied to the case. This field never has another type.

    - `BetaComplianceReviewRefusalAction object`

      At least one listed message ended in a refusal.

#### Example

```bash
curl https://api.anthropic.com/v1/compliance/review/cases/$CASE_ID/respond \
    -H 'Content-Type: application/json' \
    -H 'anthropic-version: 2026-10-21' \
    -H "Authorization: Bearer $ANTHROPIC_API_KEY" \
    -d '{
          "determination": "no_violation"
        }'
```

##### Response (200)

```json
{
  "id": "id",
  "created_at": "2019-12-27T18:11:19.117Z",
  "enforcement_action": {
    "type": "refusal"
  },
  "enforcement_actions": [
    {
      "type": "refusal"
    }
  ],
  "organization_id": "organization_id",
  "policy_categories": [
    "cyber"
  ],
  "status": {
    "type": "open"
  },
  "transcripts": [
    {
      "item_id": "item_id",
      "user_profile_id": "user_profile_id"
    }
  ],
  "type": "compliance_review_case",
  "updated_at": "2019-12-27T18:11:19.117Z",
  "workspace_id": "workspace_id"
}
```

#### Example (Claude Platform on AWS)

```bash
curl https://aws-external-anthropic.$AWS_REGION.api.aws/v1/compliance/review/cases/$CASE_ID/respond \
    -H 'Content-Type: application/json' \
    -H 'anthropic-version: 2026-10-21' \
    --aws-sigv4 "aws:amz:$AWS_REGION:aws-external-anthropic" \
    --user "$AWS_ACCESS_KEY_ID:$AWS_SECRET_ACCESS_KEY" \
    -H "x-amz-security-token: $AWS_SESSION_TOKEN" \
    -H "anthropic-workspace-id: $ANTHROPIC_AWS_WORKSPACE_ID" \
    -d '{
          "determination": "no_violation"
        }'
```

#### Example (Google Cloud, Anthropic managed)

```bash
curl https://claude.googleapis.com/v1/projects/$ANTHROPIC_GOOGLE_CLOUD_PROJECT/locations/global/claudeOrganization/invoke/v1/compliance/review/cases/$CASE_ID/respond \
    -H 'Content-Type: application/json' \
    -H 'anthropic-version: 2026-10-21' \
    -H "Authorization: Bearer $(gcloud auth application-default print-access-token)" \
    -d '{
          "determination": "no_violation"
        }'
```

## Compliance › Review › Notices

### List Review Notices

**GET** `/v1/compliance/review/notices`

List Anthropic's notices to the organizations that the API key can reach, newest first by default. A notice is returned only if the API key can read every case in its `case_ids`.

To poll, store the largest `created_at` you have read, and send it as the at-or-after filter on `created_at`. Read every page, match results by `id`, and store the new largest value after the last page.

An Admin API key with the `read:compliance_review_cases` scope can call this endpoint.

#### Query parameters

- `case_id: optional string`

  Return only notices whose `case_ids` include this case (`rvc_...`). A case that the API key can't read returns an empty list.

- `"created_at[gt]": optional string`

  Return only notices whose `created_at` is after this time.

  format: date-time

- `"created_at[gte]": optional string`

  Return notices whose `created_at` is at or after this time. Notices slightly older than this time are also returned, so that a poll misses no notice.

  format: date-time

- `"created_at[lt]": optional string`

  Return only notices whose `created_at` is before this time.

  format: date-time

- `"created_at[lte]": optional string`

  Return only notices whose `created_at` is at or before this time.

  format: date-time

- `limit: optional number`

  Number of notices to return per page, between 1 and 100. Defaults to 20.

  format: int32

- `order: optional BetaComplianceReviewOrder`

  Sort direction, by `created_at` and then by `id`. Defaults to `desc`.

  - `"asc"`

    Oldest first.

  - `"desc"`

    Newest first.

- `page: optional string`

  Opaque cursor from a previous response's `next_page`. Leave it out to get the first page. A cursor works only with the filters and sort order of the request that returned it.

#### Headers

- `"anthropic-version": optional string`

  The version of the Claude API you want to use.

  Read more about versioning and our version history [here](https://platform.claude.com/docs/en/api/versioning?sdk=http).

- `"anthropic-beta": optional array of AnthropicBeta`

  Optional header to specify the beta version(s) you want to use.

  - `string`

  - `"computer-use-2024-10-22"`

  - `"computer-use-2025-01-24"`

  - `"output-128k-2025-02-19"`

  - `"mcp-client-2025-04-04"`

  - `"mcp-client-2025-11-20"`

  - `"dev-full-thinking-2025-05-14"`

  - `"interleaved-thinking-2025-05-14"`

  - `"code-execution-2025-05-22"`

  - `"context-1m-2025-08-07"`

  - `"context-management-2025-06-27"`

  - `"model-context-window-exceeded-2025-08-26"`

  - `"fast-mode-2026-02-01"`

  - `"output-300k-2026-03-24"`

  - `"user-profiles-2026-03-24"`

  - `"user-profiles-2026-08-18"`

  - `"user-profiles-2026-09-04"`

  - `"advisor-tool-2026-03-01"`

  - `"managed-agents-2026-04-01"`

  - `"dreaming-2026-04-21"`

  - `"thinking-token-count-2026-05-13"`

  - `"server-side-fallback-2026-06-01"`

  - `"server-side-fallback-2026-07-01"`

  - `"fallback-credit-2026-06-01"`

  - `"fallback-credit-2026-07-01"`

  - `"agent-memory-2026-07-22"`

  - `"mid-conversation-tool-changes-2026-07-01"`

  - `"compact-2026-01-12"`

  - `"computer-use-2025-11-24"`

  - `"mcp-tunnels-2026-06-22"`

  - `"structured-outputs-2025-11-13"`

  - `"task-budgets-2026-03-13"`

  - `"thinking-display-updates-2026-08-18"`

  - `"mid-conversation-output-config-2026-07-01"`

  - `"thinking-binding-controls-2026-08-01"`

  - `"mid-conversation-system-clear-at-2026-08-21"`

  - `"compact-2026-09-04"`

  - `"inline-tools-2026-09-15"`

  - `"mcp-client-2026-09-15"`

  - `"ce-plugins-2026-09-01"`

  - `"spend-limit-reads-2026-09-26"`

  - `"telemetry-destinations-2026-08-11"`

  - `"webhooks-2026-10-07"`

  - `"admin-user-sign-out-2026-10-08"`

  - `"message-threads-2026-08-12"`

  - `"analytics-usage-cost-2026-08-24"`

  - `"experimental-claude-tag-2026-10-21"`

  - `"admin-ip-allowlist-2026-10-22"`

  - `"ce-claude-code-managed-settings-2026-10-06"`

  - `"ce-connectors-2026-09-16"`

  - `"ce-project-tags-2026-10-09"`

  - `"efs-2026-10-01"`

  - `"google-managed-data-controls-2026-09-01"`

  - `"mcp-client-2026-11-21"`

  - `"platform-efs-attestation-2026-11-05"`

  - `"resumption-2026-10-08"`

  - `"thinking-display-titles-2026-12-01"`

  - `"user-profiles-billing-2026-10-01"`

#### Returns

- `data: array of BetaComplianceReviewNotice`

  The notices on this page.

  - `type: "compliance_review_notice"`

    The object type, always `compliance_review_notice`.

  - `id: string`

    The unique ID of the notice (`rvn_...`).

  - `case_ids: array of string`

    The IDs of the cases that the notice is about (`rvc_...`). Empty when the notice is about the whole organization.

  - `created_at: string`

    When Anthropic sent the notice.

    format: date-time

  - `kind: BetaComplianceReviewNoticeKind`

    What kind of notice this is.

    - `BetaComplianceReviewNoticeKindResponseRequested object`

      Anthropic asks you to respond to the cases in the notice's `case_ids`.

      - `type: "response_requested"`

    - `BetaComplianceReviewNoticeKindWarning object`

      Anthropic warns the organization. If the notice needs an answer, its `message` explains how to reply.

      - `type: "warning"`

    - `BetaComplianceReviewNoticeKindQuestion object`

      Anthropic asks the organization a question. The notice's `message` explains how to reply.

      - `type: "question"`

    - `BetaComplianceReviewNoticeKindActionTaken object`

      Anthropic took an action, such as a suspension. If the notice needs an answer, its `message` explains how to reply.

      - `type: "action_taken"`

      - `action: BetaComplianceReviewNoticeAction`

        The action that Anthropic took.

        - `BetaComplianceReviewWarningLetterAction object`

          Anthropic emailed the organization a warning.

          - `type: "warning_letter"`

        - `BetaComplianceReviewOrganizationBannedAction object`

          Anthropic suspended the whole organization.

          - `type: "organization_banned"`

        - `BetaComplianceReviewOtherAction object`

          Only the notice's `message` names the action.

          - `type: "other"`

  - `message: string`

    The text of the notice.

  - `organization_id: string`

    The UUID of the organization that the notice is for.

  - `respond_by: string or null`

    The time by which Anthropic asks for an answer. Null when there is no deadline. Missing it changes nothing on a case, and the time to respond to a case can end before it.

    format: date-time

- `next_page: string or null`

  Cursor for the next page. Null on the last page.

#### Example

```bash
curl https://api.anthropic.com/v1/compliance/review/notices \
    -H 'anthropic-version: 2026-10-21' \
    -H "Authorization: Bearer $ANTHROPIC_API_KEY"
```

##### Response (200)

```json
{
  "data": [
    {
      "id": "id",
      "case_ids": [
        "string"
      ],
      "created_at": "2019-12-27T18:11:19.117Z",
      "kind": {
        "type": "response_requested"
      },
      "message": "message",
      "organization_id": "organization_id",
      "respond_by": "2019-12-27T18:11:19.117Z",
      "type": "compliance_review_notice"
    }
  ],
  "next_page": "next_page"
}
```

#### Example (Claude Platform on AWS)

```bash
curl https://aws-external-anthropic.$AWS_REGION.api.aws/v1/compliance/review/notices \
    -H 'anthropic-version: 2026-10-21' \
    --aws-sigv4 "aws:amz:$AWS_REGION:aws-external-anthropic" \
    --user "$AWS_ACCESS_KEY_ID:$AWS_SECRET_ACCESS_KEY" \
    -H "x-amz-security-token: $AWS_SESSION_TOKEN" \
    -H "anthropic-workspace-id: $ANTHROPIC_AWS_WORKSPACE_ID"
```

#### Example (Google Cloud, Anthropic managed)

```bash
curl https://claude.googleapis.com/v1/projects/$ANTHROPIC_GOOGLE_CLOUD_PROJECT/locations/global/claudeOrganization/invoke/v1/compliance/review/notices \
    -H 'anthropic-version: 2026-10-21' \
    -H "Authorization: Bearer $(gcloud auth application-default print-access-token)"
```

### Get Review Notice

**GET** `/v1/compliance/review/notices/{notice_id}`

Read one review notice.

A notice that the API key can't list returns the same 404 as a notice that doesn't exist.

An Admin API key with the `read:compliance_review_cases` scope can call this endpoint.

#### Path parameters

- `notice_id: string`

  The ID of the notice (`rvn_...`).

#### Headers

- `"anthropic-version": optional string`

  The version of the Claude API you want to use.

  Read more about versioning and our version history [here](https://platform.claude.com/docs/en/api/versioning?sdk=http).

- `"anthropic-beta": optional array of AnthropicBeta`

  Optional header to specify the beta version(s) you want to use.

  - `string`

  - `"computer-use-2024-10-22"`

  - `"computer-use-2025-01-24"`

  - `"output-128k-2025-02-19"`

  - `"mcp-client-2025-04-04"`

  - `"mcp-client-2025-11-20"`

  - `"dev-full-thinking-2025-05-14"`

  - `"interleaved-thinking-2025-05-14"`

  - `"code-execution-2025-05-22"`

  - `"context-1m-2025-08-07"`

  - `"context-management-2025-06-27"`

  - `"model-context-window-exceeded-2025-08-26"`

  - `"fast-mode-2026-02-01"`

  - `"output-300k-2026-03-24"`

  - `"user-profiles-2026-03-24"`

  - `"user-profiles-2026-08-18"`

  - `"user-profiles-2026-09-04"`

  - `"advisor-tool-2026-03-01"`

  - `"managed-agents-2026-04-01"`

  - `"dreaming-2026-04-21"`

  - `"thinking-token-count-2026-05-13"`

  - `"server-side-fallback-2026-06-01"`

  - `"server-side-fallback-2026-07-01"`

  - `"fallback-credit-2026-06-01"`

  - `"fallback-credit-2026-07-01"`

  - `"agent-memory-2026-07-22"`

  - `"mid-conversation-tool-changes-2026-07-01"`

  - `"compact-2026-01-12"`

  - `"computer-use-2025-11-24"`

  - `"mcp-tunnels-2026-06-22"`

  - `"structured-outputs-2025-11-13"`

  - `"task-budgets-2026-03-13"`

  - `"thinking-display-updates-2026-08-18"`

  - `"mid-conversation-output-config-2026-07-01"`

  - `"thinking-binding-controls-2026-08-01"`

  - `"mid-conversation-system-clear-at-2026-08-21"`

  - `"compact-2026-09-04"`

  - `"inline-tools-2026-09-15"`

  - `"mcp-client-2026-09-15"`

  - `"ce-plugins-2026-09-01"`

  - `"spend-limit-reads-2026-09-26"`

  - `"telemetry-destinations-2026-08-11"`

  - `"webhooks-2026-10-07"`

  - `"admin-user-sign-out-2026-10-08"`

  - `"message-threads-2026-08-12"`

  - `"analytics-usage-cost-2026-08-24"`

  - `"experimental-claude-tag-2026-10-21"`

  - `"admin-ip-allowlist-2026-10-22"`

  - `"ce-claude-code-managed-settings-2026-10-06"`

  - `"ce-connectors-2026-09-16"`

  - `"ce-project-tags-2026-10-09"`

  - `"efs-2026-10-01"`

  - `"google-managed-data-controls-2026-09-01"`

  - `"mcp-client-2026-11-21"`

  - `"platform-efs-attestation-2026-11-05"`

  - `"resumption-2026-10-08"`

  - `"thinking-display-titles-2026-12-01"`

  - `"user-profiles-billing-2026-10-01"`

#### Returns

- `BetaComplianceReviewNotice object`

  A message from Anthropic to an organization about its review cases or about the organization as a whole, such as a request to respond by a date, a warning, or a question. A notice doesn't change after Anthropic sends it.

  - `type: "compliance_review_notice"`

    The object type, always `compliance_review_notice`.

  - `id: string`

    The unique ID of the notice (`rvn_...`).

  - `case_ids: array of string`

    The IDs of the cases that the notice is about (`rvc_...`). Empty when the notice is about the whole organization.

  - `created_at: string`

    When Anthropic sent the notice.

    format: date-time

  - `kind: BetaComplianceReviewNoticeKind`

    What kind of notice this is.

    - `BetaComplianceReviewNoticeKindResponseRequested object`

      Anthropic asks you to respond to the cases in the notice's `case_ids`.

      - `type: "response_requested"`

    - `BetaComplianceReviewNoticeKindWarning object`

      Anthropic warns the organization. If the notice needs an answer, its `message` explains how to reply.

      - `type: "warning"`

    - `BetaComplianceReviewNoticeKindQuestion object`

      Anthropic asks the organization a question. The notice's `message` explains how to reply.

      - `type: "question"`

    - `BetaComplianceReviewNoticeKindActionTaken object`

      Anthropic took an action, such as a suspension. If the notice needs an answer, its `message` explains how to reply.

      - `type: "action_taken"`

      - `action: BetaComplianceReviewNoticeAction`

        The action that Anthropic took.

        - `BetaComplianceReviewWarningLetterAction object`

          Anthropic emailed the organization a warning.

          - `type: "warning_letter"`

        - `BetaComplianceReviewOrganizationBannedAction object`

          Anthropic suspended the whole organization.

          - `type: "organization_banned"`

        - `BetaComplianceReviewOtherAction object`

          Only the notice's `message` names the action.

          - `type: "other"`

  - `message: string`

    The text of the notice.

  - `organization_id: string`

    The UUID of the organization that the notice is for.

  - `respond_by: string or null`

    The time by which Anthropic asks for an answer. Null when there is no deadline. Missing it changes nothing on a case, and the time to respond to a case can end before it.

    format: date-time

#### Example

```bash
curl https://api.anthropic.com/v1/compliance/review/notices/$NOTICE_ID \
    -H 'anthropic-version: 2026-10-21' \
    -H "Authorization: Bearer $ANTHROPIC_API_KEY"
```

##### Response (200)

```json
{
  "id": "id",
  "case_ids": [
    "string"
  ],
  "created_at": "2019-12-27T18:11:19.117Z",
  "kind": {
    "type": "response_requested"
  },
  "message": "message",
  "organization_id": "organization_id",
  "respond_by": "2019-12-27T18:11:19.117Z",
  "type": "compliance_review_notice"
}
```

## Compliance › Review › Items

### Get Review Item

**GET** `/v1/compliance/review/items/{item_id}`

Get a message that Anthropic flagged for your organization to review, including its request and response. If the message was recorded with a user profile, send the profile's ID in the `anthropic-user-profile-id` header.

In a Claude Console organization, use an OAuth token with the `flagged_messages:read` scope. The token's user or service account must have the Admin role.

A Compliance Access Key needs the `read:compliance_review_items` scope. A key of a parent organization, or of an organization under one, can use `read:compliance_user_data` or `read:org_audit` instead.

A 404 means the message doesn't exist, isn't flagged or can't be read with your credential. Flagged messages may also return a 404 if they're outside your credential's organization or belong to your end customer's user profile or Workspace.

A 400 may include one of these codes in `error.details.error_code`:

- `cmek_key_disabled`, `storage_bucket_unreadable` or `customer_storage_refusal_unattributed` means access to your encryption key or storage bucket was refused.
- `api_key_not_restricted_to_organization` means your API key covers all organizations under a parent that has the Compliance API turned off. Create a new key in the organization where your current key was created, which has the Compliance API on. Choose "Only this organization" if you see that option.

#### Path parameters

- `item_id: string`

  The ID of the item. For a message, its ID as the client received it or as a review case lists it, such as `msg_...`.

#### Headers

- `"anthropic-version": optional string`

  The version of the Claude API you want to use.

  Read more about versioning and our version history [here](https://platform.claude.com/docs/en/api/versioning?sdk=http).

- `"anthropic-beta": optional array of AnthropicBeta`

  Optional header to specify the beta version(s) you want to use.

  - `string`

  - `"computer-use-2024-10-22"`

  - `"computer-use-2025-01-24"`

  - `"output-128k-2025-02-19"`

  - `"mcp-client-2025-04-04"`

  - `"mcp-client-2025-11-20"`

  - `"dev-full-thinking-2025-05-14"`

  - `"interleaved-thinking-2025-05-14"`

  - `"code-execution-2025-05-22"`

  - `"context-1m-2025-08-07"`

  - `"context-management-2025-06-27"`

  - `"model-context-window-exceeded-2025-08-26"`

  - `"fast-mode-2026-02-01"`

  - `"output-300k-2026-03-24"`

  - `"user-profiles-2026-03-24"`

  - `"user-profiles-2026-08-18"`

  - `"user-profiles-2026-09-04"`

  - `"advisor-tool-2026-03-01"`

  - `"managed-agents-2026-04-01"`

  - `"dreaming-2026-04-21"`

  - `"thinking-token-count-2026-05-13"`

  - `"server-side-fallback-2026-06-01"`

  - `"server-side-fallback-2026-07-01"`

  - `"fallback-credit-2026-06-01"`

  - `"fallback-credit-2026-07-01"`

  - `"agent-memory-2026-07-22"`

  - `"mid-conversation-tool-changes-2026-07-01"`

  - `"compact-2026-01-12"`

  - `"computer-use-2025-11-24"`

  - `"mcp-tunnels-2026-06-22"`

  - `"structured-outputs-2025-11-13"`

  - `"task-budgets-2026-03-13"`

  - `"thinking-display-updates-2026-08-18"`

  - `"mid-conversation-output-config-2026-07-01"`

  - `"thinking-binding-controls-2026-08-01"`

  - `"mid-conversation-system-clear-at-2026-08-21"`

  - `"compact-2026-09-04"`

  - `"inline-tools-2026-09-15"`

  - `"mcp-client-2026-09-15"`

  - `"ce-plugins-2026-09-01"`

  - `"spend-limit-reads-2026-09-26"`

  - `"telemetry-destinations-2026-08-11"`

  - `"webhooks-2026-10-07"`

  - `"admin-user-sign-out-2026-10-08"`

  - `"message-threads-2026-08-12"`

  - `"analytics-usage-cost-2026-08-24"`

  - `"experimental-claude-tag-2026-10-21"`

  - `"admin-ip-allowlist-2026-10-22"`

  - `"ce-claude-code-managed-settings-2026-10-06"`

  - `"ce-connectors-2026-09-16"`

  - `"ce-project-tags-2026-10-09"`

  - `"efs-2026-10-01"`

  - `"google-managed-data-controls-2026-09-01"`

  - `"mcp-client-2026-11-21"`

  - `"platform-efs-attestation-2026-11-05"`

  - `"resumption-2026-10-08"`

  - `"thinking-display-titles-2026-12-01"`

  - `"user-profiles-billing-2026-10-01"`

- `"anthropic-user-profile-id": optional string`

  The ID of the user profile that the message was recorded with (`uprof_...`). Send it for a message recorded with a user profile, and leave it out for a message recorded with none.

#### Returns

- `BetaComplianceReviewItem object`

  One stored item that the organization it belongs to can read for review.

  - `type: "compliance_review_item"`

    The object type, always `compliance_review_item`.

  - `actor: BetaComplianceReviewActor or null`

    For a message, who it is attributed to. Null when no sender was recorded. New types can appear, so accept a type that you don't know.

    - `BetaComplianceReviewUserActor object`

      A user: the signed-in user who sent the message, the user that the sending API key is linked to, or the creator of a key in a Claude Code Workspace.

      - `type: "user_actor"`

      - `email_address: string or null`

        The user's email address. Set only for a current member of an organization that the API key can read.

      - `user_id: string`

        The ID of the user (`user_...`).

    - `BetaComplianceReviewAPIActor object`

      An API key, when the message is attributed to no user or service account.

      - `type: "api_actor"`

      - `api_key_id: string`

        The ID of the API key (`apikey_...`).

    - `BetaComplianceReviewServiceAccountActor object`

      A service account.

      - `type: "service_account_actor"`

      - `service_account_id: string`

        The ID of the service account (`svac_...`).

    - `BetaComplianceReviewFederatedActor object`

      The cloud identity that sent the message through Claude Models on Google Cloud (Anthropic managed) or Claude Platform on AWS.

      - `type: "federated_actor"`

      - `provider: BetaComplianceReviewFederatedActorProvider`

        The cloud account that the identity called from. New types can appear, so accept a type that you don't know.

        - `BetaComplianceReviewAWSProvider object`

          An AWS account.

          - `type: "aws"`

          - `account_id: string`

            The ID of the AWS account.

          - `signed_principal: string`

            The ARN of the caller's IAM principal, which AWS signed.

        - `BetaComplianceReviewGCPProvider object`

          A Google Cloud project.

          - `type: "gcp"`

          - `project_number: string`

            The number of the Google Cloud project.

      - `subject: string`

        The identity, as its cloud names it. On AWS, the ARN of the caller's session, or of its IAM principal when there is none. The last part of a role session's ARN is the session name, which the caller may have chosen. AWS signed `provider.signed_principal`.

  - `content_expires_at: string`

    Read the item, and save any copy you need, by this time. The item can stop being readable sooner.

    format: date-time

  - `created_at: string`

    For a message, when Anthropic received the call.

    format: date-time

  - `details: BetaComplianceReviewItemDetails`

    What is particular to this kind of item. New types can appear, so accept a type that you don't know.

    - `BetaComplianceReviewMessageDetails object`

      A message sent to Claude.

      - `type: "message"`

      - `content: BetaComplianceReviewMessageContent or null`

        The stored request and response. Null when `content_unavailable_reason` is set. New types can appear, so accept a type that you don't know.

        - `BetaComplianceReviewCreateMessageContent object`

          A request to create a message, and its response.

          - `type: "create_message"`

          - `request: map[unknown]`

            The `POST /v1/messages` request body, without thinking blocks or unpublished fields. For a user's message from an Anthropic app, such as Claude Code, `system` is a placeholder.

          - `response: BetaMessage or null`

            The model's `Message`, without thinking blocks or unpublished fields. Null when no response was stored, for example because the client disconnected.

            - `type: "message"`

              Object type.

              For Messages, this is always `"message"`.

              default: message

            - `id: string`

              Unique object identifier.

              The format and length of IDs may change over time.

            - `container: BetaContainer or null`

              Information about the container used in this request.

              This will be non-null if a container tool (e.g. code execution) was used.

              - `id: string`

                Identifier for the container used in this request

              - `expires_at: string`

                The time at which the container will expire.

                format: date-time

              - `skills: array of BetaContainerSkill or null`

                Skills loaded in the container

                - `type: "anthropic" or "custom"`

                  Type of skill - either 'anthropic' (built-in) or 'custom' (user-defined)

                  - `"anthropic"`

                  - `"custom"`

                - `skill_id: string`

                  Skill ID

                  minLength: 1, maxLength: 64

                - `version: string`

                  The resolved version: a skill version ID for custom skills.

                  minLength: 1, maxLength: 64

            - `content: array of BetaContentBlock`

              Content generated by the model.

              This is an array of content blocks, each of which has a `type` that determines its shape.

              Example:

              ```json
              [{"type": "text", "text": "Hi, I'm Claude."}]
              ```

              If the request input `messages` ended with an `assistant` turn, then the response `content` will continue directly from that last turn. You can use this to constrain the model's output.

              For example, if the input `messages` were:

              ```json
              [
                {"role": "user", "content": "What's the Greek name for Sun? (A) Sol (B) Helios (C) Sun"},
                {"role": "assistant", "content": "The best answer is ("}
              ]
              ```

              Then the response `content` might be:

              ```json
              [{"type": "text", "text": "B)"}]
              ```

              - `BetaTextBlock object`

                - `type: "text"`

                  default: text

                - `citations: array of BetaTextCitation or null`

                  Citations supporting the text block.

                  The type of citation returned will depend on the type of document being cited. Citing a PDF results in `page_location`, plain text results in `char_location`, and content document results in `content_block_location`.

                  - `BetaCitationCharLocation object`

                    - `type: "char_location"`

                      default: char_location

                    - `cited_text: string`

                    - `document_index: number`

                      minimum: 0

                    - `document_title: string or null`

                    - `end_char_index: number`

                    - `file_id: string or null`

                    - `start_char_index: number`

                      minimum: 0

                  - `BetaCitationPageLocation object`

                    - `type: "page_location"`

                      default: page_location

                    - `cited_text: string`

                    - `document_index: number`

                      minimum: 0

                    - `document_title: string or null`

                    - `end_page_number: number`

                    - `file_id: string or null`

                    - `start_page_number: number`

                      minimum: 1

                  - `BetaCitationContentBlockLocation object`

                    - `type: "content_block_location"`

                      default: content_block_location

                    - `cited_text: string`

                      The full text of the cited block range, concatenated.

                      Always equals the contents of `content[start_block_index:end_block_index]` joined together. The text block is the minimal citable unit; this field is never a substring of a single block. Not counted toward output tokens, and not counted toward input tokens when sent back in subsequent turns.

                    - `document_index: number`

                      minimum: 0

                    - `document_title: string or null`

                    - `end_block_index: number`

                      Exclusive 0-based end index of the cited block range in the source's `content` array.

                      Always greater than `start_block_index`; a single-block citation has `end_block_index = start_block_index + 1`.

                    - `file_id: string or null`

                    - `start_block_index: number`

                      0-based index of the first cited block in the source's `content` array.

                      minimum: 0

                  - `BetaCitationsWebSearchResultLocation object`

                    - `type: "web_search_result_location"`

                      default: web_search_result_location

                    - `cited_text: string`

                    - `encrypted_index: string`

                    - `title: string or null`

                      maxLength: 512

                    - `url: string`

                  - `BetaCitationSearchResultLocation object`

                    - `type: "search_result_location"`

                      default: search_result_location

                    - `cited_text: string`

                      The full text of the cited block range, concatenated.

                      Always equals the contents of `content[start_block_index:end_block_index]` joined together. The text block is the minimal citable unit; this field is never a substring of a single block. Not counted toward output tokens, and not counted toward input tokens when sent back in subsequent turns.

                    - `end_block_index: number`

                      Exclusive 0-based end index of the cited block range in the source's `content` array.

                      Always greater than `start_block_index`; a single-block citation has `end_block_index = start_block_index + 1`.

                    - `search_result_index: number`

                      0-based index of the cited search result among all `search_result` content blocks in the request, in the order they appear across messages and tool results.

                      Counted separately from `document_index`; server-side web search results are not included in this count.

                      minimum: 0

                    - `source: string`

                    - `start_block_index: number`

                      0-based index of the first cited block in the source's `content` array.

                      minimum: 0

                    - `title: string or null`

                - `text: string`

              - `BetaThinkingBlock object`

                - `type: "thinking"`

                  default: thinking

                - `signature: string`

                  A value used to verify that this thinking block was generated by Claude when it is passed back to the API.

                  This is an opaque field and should not be interpreted or parsed. When passing thinking blocks back to the API (required when using tools with extended thinking), pass them back exactly as received, with this field intact.

                  See [extended thinking](https://platform.claude.com/docs/en/build-with-claude/extended-thinking?sdk=http) for details.

                - `thinking: string`

                  The text of Claude's thinking process for this block.

              - `BetaRedactedThinkingBlock object`

                - `type: "redacted_thinking"`

                  default: redacted_thinking

                - `data: string`

                  The contents of this redacted thinking block, returned when portions of the model's thinking were safety-redacted. This field is opaque and encrypted, with no readable content.

                  Pass `redacted_thinking` blocks back to the API unchanged when continuing a multi-turn conversation.

                  See [extended thinking](https://platform.claude.com/docs/en/build-with-claude/extended-thinking?sdk=http#redacted-thinking-blocks) for details.

              - `BetaToolUseBlock object`

                - `type: "tool_use"`

                  default: tool_use

                - `id: string`

                  pattern: ^[a-zA-Z0-9_-]+$

                - `input: map[unknown]`

                - `name: string`

                  minLength: 1

                - `caller: optional BetaDirectCaller or BetaServerToolCaller or BetaServerToolCaller20260120`

                  - `BetaDirectCaller object`

                    Tool invocation directly from the model.

                    - `type: "direct"`

                  - `BetaServerToolCaller object`

                    Tool invocation generated by a server-side tool.

                    - `type: "code_execution_20250825"`

                    - `tool_id: string`

                      pattern: ^srvtoolu_[a-zA-Z0-9_]+$

                  - `BetaServerToolCaller20260120 object`

                    - `type: "code_execution_20260120"`

                    - `tool_id: string`

                      pattern: ^srvtoolu_[a-zA-Z0-9_]+$

                - `toolset_name: optional string or null`

                  For a toolset member tool_use, the toolset family.

                  minLength: 1, maxLength: 64, pattern: ^[a-zA-Z0-9_-]+$

              - `BetaServerToolUseBlock object`

                - `type: "server_tool_use"`

                  default: server_tool_use

                - `id: string`

                  pattern: ^srvtoolu_[a-zA-Z0-9_]+$

                - `input: map[unknown]`

                - `name: "advisor" or "web_search" or "web_fetch" or 5 more`

                  - `"advisor"`

                  - `"web_search"`

                  - `"web_fetch"`

                  - `"code_execution"`

                  - `"bash_code_execution"`

                  - `"text_editor_code_execution"`

                  - `"tool_search_tool_regex"`

                  - `"tool_search_tool_bm25"`

                - `caller: optional BetaDirectCaller or BetaServerToolCaller or BetaServerToolCaller20260120`

                  - `BetaDirectCaller object`

                    Tool invocation directly from the model.

                  - `BetaServerToolCaller object`

                    Tool invocation generated by a server-side tool.

                  - `BetaServerToolCaller20260120 object`

              - `BetaWebSearchToolResultBlock object`

                - `type: "web_search_tool_result"`

                  default: web_search_tool_result

                - `content: BetaWebSearchToolResultBlockContent`

                  - `BetaWebSearchToolResultErrorObject object`

                    - `type: "web_search_tool_result_error"`

                      default: web_search_tool_result_error

                    - `error_code: BetaWebSearchToolResultErrorCode`

                      - `"invalid_tool_input"`

                      - `"unavailable"`

                      - `"max_uses_exceeded"`

                      - `"too_many_requests"`

                      - `"query_too_long"`

                      - `"request_too_large"`

                  - `array of BetaWebSearchResultBlock`

                    - `type: "web_search_result"`

                      default: web_search_result

                    - `encrypted_content: string`

                    - `page_age: string or null`

                    - `title: string`

                    - `url: string`

                - `tool_use_id: string`

                  pattern: ^srvtoolu_[a-zA-Z0-9_]+$

                - `caller: optional BetaDirectCaller or BetaServerToolCaller or BetaServerToolCaller20260120`

                  - `BetaDirectCaller object`

                    Tool invocation directly from the model.

                  - `BetaServerToolCaller object`

                    Tool invocation generated by a server-side tool.

                  - `BetaServerToolCaller20260120 object`

              - `BetaWebFetchToolResultBlock object`

                - `type: "web_fetch_tool_result"`

                  default: web_fetch_tool_result

                - `content: BetaWebFetchToolResultErrorBlock or BetaWebFetchBlock`

                  - `BetaWebFetchToolResultErrorBlock object`

                    - `type: "web_fetch_tool_result_error"`

                      default: web_fetch_tool_result_error

                    - `error_code: BetaWebFetchToolResultErrorCode`

                      - `"invalid_tool_input"`

                      - `"url_too_long"`

                      - `"url_not_allowed"`

                      - `"url_not_in_prior_context"`

                      - `"url_not_accessible"`

                      - `"unsupported_content_type"`

                      - `"too_many_requests"`

                      - `"max_uses_exceeded"`

                      - `"unavailable"`

                      - `"content_too_large"`

                  - `BetaWebFetchBlock object`

                    - `type: "web_fetch_result"`

                      default: web_fetch_result

                    - `content: BetaDocumentBlock`

                      - `type: "document"`

                        default: document

                      - `citations: BetaCitationConfig or null`

                        Citation configuration for the document

                        - `enabled: boolean`

                          default: false

                      - `source: BetaBase64PDFSource or BetaPlainTextSource`

                        - `BetaBase64PDFSource object`

                          - `type: "base64"`

                          - `data: string`

                            format: byte

                          - `media_type: "application/pdf"`

                        - `BetaPlainTextSource object`

                          - `type: "text"`

                          - `data: string`

                          - `media_type: "text/plain"`

                      - `title: string or null`

                        The title of the document

                    - `retrieved_at: string or null`

                      ISO 8601 timestamp when the content was retrieved

                    - `url: string`

                      Fetched content URL

                - `tool_use_id: string`

                  pattern: ^srvtoolu_[a-zA-Z0-9_]+$

                - `caller: optional BetaDirectCaller or BetaServerToolCaller or BetaServerToolCaller20260120`

                  - `BetaDirectCaller object`

                    Tool invocation directly from the model.

                  - `BetaServerToolCaller object`

                    Tool invocation generated by a server-side tool.

                  - `BetaServerToolCaller20260120 object`

              - `BetaAdvisorToolResultBlock object`

                - `type: "advisor_tool_result"`

                  default: advisor_tool_result

                - `content: BetaAdvisorToolResultErrorObject or BetaAdvisorResultBlock or BetaAdvisorRedactedResultBlock`

                  - `BetaAdvisorToolResultErrorObject object`

                    - `type: "advisor_tool_result_error"`

                      default: advisor_tool_result_error

                    - `error_code: "max_uses_exceeded" or "prompt_too_long" or "too_many_requests" or 4 more`

                      - `"max_uses_exceeded"`

                      - `"prompt_too_long"`

                      - `"too_many_requests"`

                      - `"overloaded"`

                      - `"unavailable"`

                      - `"execution_time_exceeded"`

                      - `"model_not_found"`

                  - `BetaAdvisorResultBlock object`

                    - `type: "advisor_result"`

                      default: advisor_result

                    - `stop_reason: string or null`

                      The advisor sub-inference's stop reason (same values as the top-level message `stop_reason`). `max_tokens` indicates the advisor's output was truncated at the tool's `max_tokens` value or the advisor model's policy cap.

                    - `text: string`

                  - `BetaAdvisorRedactedResultBlock object`

                    - `type: "advisor_redacted_result"`

                      default: advisor_redacted_result

                    - `encrypted_content: string`

                      Opaque blob containing the advisor's output. Round-trip verbatim; do not inspect or modify.

                    - `stop_reason: string or null`

                      The advisor sub-inference's stop reason (same values as the top-level message `stop_reason`).

                - `tool_use_id: string`

                  pattern: ^srvtoolu_[a-zA-Z0-9_]+$

              - `BetaCodeExecutionToolResultBlock object`

                - `type: "code_execution_tool_result"`

                  default: code_execution_tool_result

                - `content: BetaCodeExecutionToolResultBlockContent`

                  - `BetaCodeExecutionToolResultErrorObject object`

                    - `type: "code_execution_tool_result_error"`

                      default: code_execution_tool_result_error

                    - `error_code: BetaCodeExecutionToolResultErrorCode`

                      - `"invalid_tool_input"`

                      - `"unavailable"`

                      - `"too_many_requests"`

                      - `"execution_time_exceeded"`

                  - `BetaCodeExecutionResultBlock object`

                    - `type: "code_execution_result"`

                      default: code_execution_result

                    - `content: array of BetaCodeExecutionOutputBlock`

                      - `type: "code_execution_output"`

                        default: code_execution_output

                      - `file_id: string`

                    - `return_code: number`

                    - `stderr: string`

                    - `stdout: string`

                  - `BetaEncryptedCodeExecutionResultBlock object`

                    The output and exit code of Python code that Claude ran with the code execution tool, with standard output in encrypted form.

                    The API returns this block in place of `code_execution_result` when the code called the web search tool.

                    See the [programmatic tool calling guide](https://platform.claude.com/docs/en/agents-and-tools/tool-use/programmatic-tool-calling?sdk=http) to learn more about programmatic tool calling.

                    - `type: "encrypted_code_execution_result"`

                      default: encrypted_code_execution_result

                    - `content: array of BetaCodeExecutionOutputBlock`

                      - `type: "code_execution_output"`

                        default: code_execution_output

                      - `file_id: string`

                    - `encrypted_stdout: string`

                    - `return_code: number`

                    - `stderr: string`

                - `tool_use_id: string`

                  pattern: ^srvtoolu_[a-zA-Z0-9_]+$

              - `BetaBashCodeExecutionToolResultBlock object`

                - `type: "bash_code_execution_tool_result"`

                  default: bash_code_execution_tool_result

                - `content: BetaBashCodeExecutionToolResultErrorObject or BetaBashCodeExecutionResultBlock`

                  - `BetaBashCodeExecutionToolResultErrorObject object`

                    - `type: "bash_code_execution_tool_result_error"`

                      default: bash_code_execution_tool_result_error

                    - `error_code: "invalid_tool_input" or "unavailable" or "too_many_requests" or 2 more`

                      - `"invalid_tool_input"`

                      - `"unavailable"`

                      - `"too_many_requests"`

                      - `"execution_time_exceeded"`

                      - `"output_file_too_large"`

                  - `BetaBashCodeExecutionResultBlock object`

                    - `type: "bash_code_execution_result"`

                      default: bash_code_execution_result

                    - `content: array of BetaBashCodeExecutionOutputBlock`

                      - `type: "bash_code_execution_output"`

                        default: bash_code_execution_output

                      - `file_id: string`

                    - `return_code: number`

                    - `stderr: string`

                    - `stdout: string`

                - `tool_use_id: string`

                  pattern: ^srvtoolu_[a-zA-Z0-9_]+$

              - `BetaTextEditorCodeExecutionToolResultBlock object`

                - `type: "text_editor_code_execution_tool_result"`

                  default: text_editor_code_execution_tool_result

                - `content: BetaTextEditorCodeExecutionToolResultErrorObject or BetaTextEditorCodeExecutionViewResultBlock or BetaTextEditorCodeExecutionCreateResultBlock or BetaTextEditorCodeExecutionStrReplaceResultBlock`

                  - `BetaTextEditorCodeExecutionToolResultErrorObject object`

                    - `type: "text_editor_code_execution_tool_result_error"`

                      default: text_editor_code_execution_tool_result_error

                    - `error_code: "invalid_tool_input" or "unavailable" or "too_many_requests" or 2 more`

                      - `"invalid_tool_input"`

                      - `"unavailable"`

                      - `"too_many_requests"`

                      - `"execution_time_exceeded"`

                      - `"file_not_found"`

                    - `error_message: string or null`

                  - `BetaTextEditorCodeExecutionViewResultBlock object`

                    - `type: "text_editor_code_execution_view_result"`

                      default: text_editor_code_execution_view_result

                    - `content: string`

                    - `file_type: "text" or "image" or "pdf"`

                      - `"text"`

                      - `"image"`

                      - `"pdf"`

                    - `num_lines: number or null`

                    - `start_line: number or null`

                    - `total_lines: number or null`

                  - `BetaTextEditorCodeExecutionCreateResultBlock object`

                    - `type: "text_editor_code_execution_create_result"`

                      default: text_editor_code_execution_create_result

                    - `is_file_update: boolean`

                  - `BetaTextEditorCodeExecutionStrReplaceResultBlock object`

                    - `type: "text_editor_code_execution_str_replace_result"`

                      default: text_editor_code_execution_str_replace_result

                    - `lines: array of string or null`

                    - `new_lines: number or null`

                    - `new_start: number or null`

                    - `old_lines: number or null`

                    - `old_start: number or null`

                - `tool_use_id: string`

                  pattern: ^srvtoolu_[a-zA-Z0-9_]+$

              - `BetaToolSearchToolResultBlock object`

                - `type: "tool_search_tool_result"`

                  default: tool_search_tool_result

                - `content: BetaToolSearchToolResultErrorObject or BetaToolSearchToolSearchResultBlock`

                  - `BetaToolSearchToolResultErrorObject object`

                    - `type: "tool_search_tool_result_error"`

                      default: tool_search_tool_result_error

                    - `error_code: "invalid_tool_input" or "unavailable" or "too_many_requests" or "execution_time_exceeded"`

                      - `"invalid_tool_input"`

                      - `"unavailable"`

                      - `"too_many_requests"`

                      - `"execution_time_exceeded"`

                    - `error_message: string or null`

                  - `BetaToolSearchToolSearchResultBlock object`

                    - `type: "tool_search_tool_search_result"`

                      default: tool_search_tool_search_result

                    - `tool_references: array of BetaToolReferenceBlock`

                      - `type: "tool_reference"`

                        default: tool_reference

                      - `tool_name: string`

                        minLength: 1, maxLength: 256, pattern: ^[a-zA-Z0-9_-]{1,256}$

                - `tool_use_id: string`

                  pattern: ^srvtoolu_[a-zA-Z0-9_]+$

              - `BetaMCPToolUseBlock object`

                - `type: "mcp_tool_use"`

                  default: mcp_tool_use

                - `id: string`

                  pattern: ^[a-zA-Z0-9_-]+$

                - `input: map[unknown]`

                - `name: string`

                  The name of the MCP tool

                - `server_name: string`

                  The name of the MCP server

              - `BetaMCPToolResultBlock object`

                - `type: "mcp_tool_result"`

                  default: mcp_tool_result

                - `content: string or array of BetaMCPToolResultContent`

                  - `string`

                  - `BetaMCPToolResultBlockContent = array of BetaMCPToolResultContent`

                    - `BetaTextBlock object`

                    - `BetaMCPToolResultImageBlock object`

                      An image that an MCP tool returned. A `text` block takes the place of an image that is left out.

                      - `type: "image"`

                        default: image

                      - `source: BetaBase64ImageSource`

                        The image's media type and base64 data.

                        - `BetaBase64ImageSource object`

                          - `type: "base64"`

                          - `data: string`

                            format: byte

                          - `media_type: "image/jpeg" or "image/png" or "image/gif" or "image/webp"`

                            - `"image/jpeg"`

                            - `"image/png"`

                            - `"image/gif"`

                            - `"image/webp"`

                - `is_error: boolean`

                  default: false

                - `tool_use_id: string`

                  pattern: ^[a-zA-Z0-9_-]+$

              - `BetaContainerUploadBlock object`

                Response model for a file uploaded to the container.

                - `type: "container_upload"`

                  default: container_upload

                - `file_id: string`

              - `BetaCompactionBlock object`

                A summary that stands in for the messages it summarizes.

                A block that carries a `signature` (the compact-2026-09-04 beta) never has
                null content. A block without a `signature` has null content when no
                summary was produced. A block with null content can be sent back as
                returned, and the server ignores it.

                - `type: "compaction"`

                  default: compaction

                - `content: string or null`

                  The summary text, or null when no summary was produced. Never null on a block that carries a `signature`.

                - `encrypted_content: string or null`

                  Opaque metadata from prior compaction, to be round-tripped verbatim

                - `signature: optional string or null`

                  Signature over the summary, to be sent back with the block verbatim

                - `tool_changes: optional array of BetaResponseToolAdditionBlock or BetaResponseToolRemovalBlock or null`

                  Under compact-2026-09-04, the `tool_addition` and `tool_removal` blocks that take the request's `tools` to the tool set in effect when the summarized messages end. Absent, never `[]`, when those messages held no tool block or the server did not record the changes. The request's `tools` then apply after the summary, and a caller that still needs the changes sends them itself in a `role: "system"` message after the block. Send the block back unchanged. `null` and `[]` sent back mean absent.

                  - `BetaResponseToolAdditionBlock object`

                    An entry of a `compaction` block's `tool_changes`: a tool the
                    compacted range made available, as a reference to a `tools` entry or
                    MCP toolset, or as the tool definition in effect at the end of the
                    range, by value. Send it back unchanged.

                    - `type: "tool_addition"`

                      default: tool_addition

                    - `tool: BetaResponseToolChangeToolReference or BetaResponseToolChangeMCPToolReference or BetaResponseToolChangeMCPToolsetReference or BetaToolChangeToolDefinition`

                      The tool made available: a reference to a `tools` entry or MCP toolset, or a `tool_definition` carrying the definition by value.

                      - `BetaResponseToolChangeToolReference object`

                        Reference to a single tool, by the name the model uses to call it, as
                        a `compaction` block's `tool_changes` entry reports it: a tool
                        declared in `tools` or defined by an earlier `tool_addition` block.
                        Send it back unchanged with the block.

                        - `type: "tool_reference"`

                          default: tool_reference

                        - `name: string`

                      - `BetaResponseToolChangeMCPToolReference object`

                        Reference to a single MCP tool, by its server and its name on that
                        server, as a `compaction` block's `tool_changes` entry reports it.
                        Send it back unchanged with the block.

                        - `type: "mcp_tool_reference"`

                          default: mcp_tool_reference

                        - `name: string`

                        - `server_name: string`

                      - `BetaResponseToolChangeMCPToolsetReference object`

                        Reference to every tool in the named MCP server's toolset, as a
                        `compaction` block's `tool_changes` entry reports it. Send it back
                        unchanged with the block.

                        - `type: "mcp_toolset_reference"`

                          default: mcp_toolset_reference

                        - `server_name: string`

                      - `BetaToolChangeToolDefinition object`

                        A tool defined by value, as a `compaction` block's `tool_changes` entry
                        reports it: `definition` is the tool's definition as it was sent, in the
                        form of a `tools` entry, without `cache_control`. Send it back unchanged
                        with the block.

                        - `type: "tool_definition"`

                          default: tool_definition

                        - `definition: BetaResponseToolUnion`

                          - `BetaResponseTool object`

                            A custom tool definition, as sent.

                            - `type: optional "custom" or null`

                            - `input_schema: BetaResponseToolInputSchema`

                              [JSON schema](https://json-schema.org/draft/2020-12) for this tool's input.

                              This defines the shape of the `input` that your tool accepts and that the model will produce.

                              - `type: "object"`

                              - `properties: optional map[unknown] or null`

                              - `required: optional array of string or null`

                            - `name: string`

                              Name of the tool.

                              This is how the tool will be called by the model and in `tool_use` blocks.

                              minLength: 1, maxLength: 128, pattern: ^[a-zA-Z0-9_-]{1,128}$

                            - `allowed_callers: optional array of "direct" or "code_execution_20250825" or "code_execution_20260120" or "code_execution_20260521"`

                              - `"direct"`

                              - `"code_execution_20250825"`

                              - `"code_execution_20260120"`

                              - `"code_execution_20260521"`

                            - `defer_loading: optional boolean`

                              If true, tool will not be included in initial system prompt. Only loaded when returned via tool_reference from tool search.

                            - `description: optional string`

                              Description of what this tool does.

                              Tool descriptions should be as detailed as possible. The more information that the model has about what the tool is and how to use it, the better it will perform. You can use natural language descriptions to reinforce important aspects of the tool input JSON schema.

                            - `eager_input_streaming: optional boolean or null`

                              Enable eager input streaming for this tool. When true, tool input parameters will be streamed incrementally as they are generated, and types will be inferred on-the-fly rather than buffering the full JSON output. When false, streaming is disabled for this tool even if the fine-grained-tool-streaming beta is active. When null (default), uses the default behavior based on beta headers.

                            - `input_examples: optional array of map[unknown]`

                            - `strict: optional boolean`

                              When true, guarantees schema validation on tool names and inputs

                          - `BetaToolBash20241022 object`

                            - `type: "bash_20241022"`

                            - `name: "bash"`

                              Name of the tool.

                              This is how the tool will be called by the model and in `tool_use` blocks.

                            - `allowed_callers: optional array of "direct" or "code_execution_20250825" or "code_execution_20260120" or "code_execution_20260521"`

                              - `"direct"`

                              - `"code_execution_20250825"`

                              - `"code_execution_20260120"`

                              - `"code_execution_20260521"`

                            - `cache_control: optional BetaCacheControlEphemeral or null`

                              Create a cache control breakpoint at this content block.

                              - `type: "ephemeral"`

                              - `ttl: optional "5m" or "1h"`

                                The time-to-live for the cache control breakpoint.

                                This may be one the following values:

                                - `5m`: 5 minutes
                                - `1h`: 1 hour

                                Defaults to `5m`. See [prompt caching pricing](https://platform.claude.com/docs/en/build-with-claude/prompt-caching?sdk=http) for details.

                                - `"5m"`

                                - `"1h"`

                            - `defer_loading: optional boolean`

                              If true, tool will not be included in initial system prompt. Only loaded when returned via tool_reference from tool search.

                            - `input_examples: optional array of map[unknown]`

                            - `strict: optional boolean`

                              When true, guarantees schema validation on tool names and inputs

                          - `BetaToolBash20250124 object`

                            - `type: "bash_20250124"`

                            - `name: "bash"`

                              Name of the tool.

                              This is how the tool will be called by the model and in `tool_use` blocks.

                            - `allowed_callers: optional array of "direct" or "code_execution_20250825" or "code_execution_20260120" or "code_execution_20260521"`

                              - `"direct"`

                              - `"code_execution_20250825"`

                              - `"code_execution_20260120"`

                              - `"code_execution_20260521"`

                            - `cache_control: optional BetaCacheControlEphemeral or null`

                              Create a cache control breakpoint at this content block.

                            - `defer_loading: optional boolean`

                              If true, tool will not be included in initial system prompt. Only loaded when returned via tool_reference from tool search.

                            - `input_examples: optional array of map[unknown]`

                            - `strict: optional boolean`

                              When true, guarantees schema validation on tool names and inputs

                          - `BetaCodeExecutionTool20250522 object`

                            - `type: "code_execution_20250522"`

                            - `name: "code_execution"`

                              Name of the tool.

                              This is how the tool will be called by the model and in `tool_use` blocks.

                            - `allowed_callers: optional array of "direct" or "code_execution_20250825" or "code_execution_20260120" or "code_execution_20260521"`

                              - `"direct"`

                              - `"code_execution_20250825"`

                              - `"code_execution_20260120"`

                              - `"code_execution_20260521"`

                            - `cache_control: optional BetaCacheControlEphemeral or null`

                              Create a cache control breakpoint at this content block.

                            - `defer_loading: optional boolean`

                              If true, tool will not be included in initial system prompt. Only loaded when returned via tool_reference from tool search.

                            - `strict: optional boolean`

                              When true, guarantees schema validation on tool names and inputs

                          - `BetaCodeExecutionTool20250825 object`

                            - `type: "code_execution_20250825"`

                            - `name: "code_execution"`

                              Name of the tool.

                              This is how the tool will be called by the model and in `tool_use` blocks.

                            - `allowed_callers: optional array of "direct" or "code_execution_20250825" or "code_execution_20260120" or "code_execution_20260521"`

                              - `"direct"`

                              - `"code_execution_20250825"`

                              - `"code_execution_20260120"`

                              - `"code_execution_20260521"`

                            - `cache_control: optional BetaCacheControlEphemeral or null`

                              Create a cache control breakpoint at this content block.

                            - `defer_loading: optional boolean`

                              If true, tool will not be included in initial system prompt. Only loaded when returned via tool_reference from tool search.

                            - `strict: optional boolean`

                              When true, guarantees schema validation on tool names and inputs

                          - `BetaCodeExecutionTool20260120 object`

                            A `tools` entry for the code execution tool, version `code_execution_20260120`. It adds REPL state persistence to version `code_execution_20250825`.

                            REPL state persistence applies with programmatic tool calling. With it, the Python interpreter state, such as variable bindings, persists across requests that reuse the container.

                            See the [code execution tool guide](https://platform.claude.com/docs/en/agents-and-tools/tool-use/code-execution-tool?sdk=http#tool-versions) to learn what each tool version adds.

                            - `type: "code_execution_20260120"`

                            - `name: "code_execution"`

                              Name of the tool.

                              This is how the tool will be called by the model and in `tool_use` blocks.

                            - `allowed_callers: optional array of "direct" or "code_execution_20250825" or "code_execution_20260120" or "code_execution_20260521"`

                              - `"direct"`

                              - `"code_execution_20250825"`

                              - `"code_execution_20260120"`

                              - `"code_execution_20260521"`

                            - `cache_control: optional BetaCacheControlEphemeral or null`

                              Create a cache control breakpoint at this content block.

                            - `defer_loading: optional boolean`

                              If true, tool will not be included in initial system prompt. Only loaded when returned via tool_reference from tool search.

                            - `strict: optional boolean`

                              When true, guarantees schema validation on tool names and inputs

                          - `BetaCodeExecutionTool20260521 object`

                            Code execution tool with REPL state persistence.

                            - `type: "code_execution_20260521"`

                            - `name: "code_execution"`

                              Name of the tool.

                              This is how the tool will be called by the model and in `tool_use` blocks.

                            - `allowed_callers: optional array of "direct" or "code_execution_20250825" or "code_execution_20260120" or "code_execution_20260521"`

                              - `"direct"`

                              - `"code_execution_20250825"`

                              - `"code_execution_20260120"`

                              - `"code_execution_20260521"`

                            - `cache_control: optional BetaCacheControlEphemeral or null`

                              Create a cache control breakpoint at this content block.

                            - `defer_loading: optional boolean`

                              If true, tool will not be included in initial system prompt. Only loaded when returned via tool_reference from tool search.

                            - `strict: optional boolean`

                              When true, guarantees schema validation on tool names and inputs

                          - `BetaBrowserToolset20260801 object`

                            The browser toolset: a single `tools[]` entry (carrying no
                            `name`) that declares the browser tool family. The model is served
                            the family's tool with any members disabled via `configs` removed
                            from its schema.

                            - `type: "browser_toolset_20260801"`

                            - `cache_control: optional BetaCacheControlEphemeral or null`

                              Create a cache control breakpoint at this content block.

                            - `configs: optional BetaBrowserToolsetConfigs or null`

                              Sparse per-member overrides, keyed by member name. Absent, null, and {} are equivalent; a member's defaults apply wherever its key is absent.

                              - `type: optional BetaBrowserTypeConfig or null`

                                `type`'s config overrides.

                                - `defer_loading: optional boolean or null`

                                  Defer loading for this member. Must resolve to the same value on every enabled member of the toolset.

                                - `enabled: optional boolean or null`

                                  Whether this member is offered to the model. Default is per member, per the toolset's documentation. A member whose enabled resolves false is withheld from the served schema.

                              - `close_tab: optional BetaBrowserCloseTabConfig or null`

                                `close_tab`'s config overrides.

                                - `defer_loading: optional boolean or null`

                                  Defer loading for this member. Must resolve to the same value on every enabled member of the toolset.

                                - `enabled: optional boolean or null`

                                  Whether this member is offered to the model. Default is per member, per the toolset's documentation. A member whose enabled resolves false is withheld from the served schema.

                              - `double_click: optional BetaBrowserDoubleClickConfig or null`

                                `double_click`'s config overrides.

                                - `defer_loading: optional boolean or null`

                                  Defer loading for this member. Must resolve to the same value on every enabled member of the toolset.

                                - `enabled: optional boolean or null`

                                  Whether this member is offered to the model. Default is per member, per the toolset's documentation. A member whose enabled resolves false is withheld from the served schema.

                              - `file_upload: optional BetaBrowserFileUploadConfig or null`

                                `file_upload`'s config overrides.

                                - `defer_loading: optional boolean or null`

                                  Defer loading for this member. Must resolve to the same value on every enabled member of the toolset.

                                - `enabled: optional boolean or null`

                                  Whether this member is offered to the model. Default is per member, per the toolset's documentation. A member whose enabled resolves false is withheld from the served schema.

                              - `find: optional BetaBrowserFindConfig or null`

                                `find`'s config overrides.

                                - `defer_loading: optional boolean or null`

                                  Defer loading for this member. Must resolve to the same value on every enabled member of the toolset.

                                - `enabled: optional boolean or null`

                                  Whether this member is offered to the model. Default is per member, per the toolset's documentation. A member whose enabled resolves false is withheld from the served schema.

                              - `form_input: optional BetaBrowserFormInputConfig or null`

                                `form_input`'s config overrides.

                                - `defer_loading: optional boolean or null`

                                  Defer loading for this member. Must resolve to the same value on every enabled member of the toolset.

                                - `enabled: optional boolean or null`

                                  Whether this member is offered to the model. Default is per member, per the toolset's documentation. A member whose enabled resolves false is withheld from the served schema.

                              - `get_page_text: optional BetaBrowserGetPageTextConfig or null`

                                `get_page_text`'s config overrides.

                                - `defer_loading: optional boolean or null`

                                  Defer loading for this member. Must resolve to the same value on every enabled member of the toolset.

                                - `enabled: optional boolean or null`

                                  Whether this member is offered to the model. Default is per member, per the toolset's documentation. A member whose enabled resolves false is withheld from the served schema.

                              - `hold_key: optional BetaBrowserHoldKeyConfig or null`

                                `hold_key`'s config overrides.

                                - `defer_loading: optional boolean or null`

                                  Defer loading for this member. Must resolve to the same value on every enabled member of the toolset.

                                - `enabled: optional boolean or null`

                                  Whether this member is offered to the model. Default is per member, per the toolset's documentation. A member whose enabled resolves false is withheld from the served schema.

                              - `hover: optional BetaBrowserHoverConfig or null`

                                `hover`'s config overrides.

                                - `defer_loading: optional boolean or null`

                                  Defer loading for this member. Must resolve to the same value on every enabled member of the toolset.

                                - `enabled: optional boolean or null`

                                  Whether this member is offered to the model. Default is per member, per the toolset's documentation. A member whose enabled resolves false is withheld from the served schema.

                              - `javascript_exec: optional BetaBrowserJavaScriptExecConfig or null`

                                `javascript_exec`'s config overrides.

                                - `defer_loading: optional boolean or null`

                                  Defer loading for this member. Must resolve to the same value on every enabled member of the toolset.

                                - `enabled: optional boolean or null`

                                  Whether this member is offered to the model. Default is per member, per the toolset's documentation. A member whose enabled resolves false is withheld from the served schema.

                              - `key: optional BetaBrowserKeyConfig or null`

                                `key`'s config overrides.

                                - `defer_loading: optional boolean or null`

                                  Defer loading for this member. Must resolve to the same value on every enabled member of the toolset.

                                - `enabled: optional boolean or null`

                                  Whether this member is offered to the model. Default is per member, per the toolset's documentation. A member whose enabled resolves false is withheld from the served schema.

                              - `left_click: optional BetaBrowserLeftClickConfig or null`

                                `left_click`'s config overrides.

                                - `defer_loading: optional boolean or null`

                                  Defer loading for this member. Must resolve to the same value on every enabled member of the toolset.

                                - `enabled: optional boolean or null`

                                  Whether this member is offered to the model. Default is per member, per the toolset's documentation. A member whose enabled resolves false is withheld from the served schema.

                              - `left_click_drag: optional BetaBrowserLeftClickDragConfig or null`

                                `left_click_drag`'s config overrides.

                                - `defer_loading: optional boolean or null`

                                  Defer loading for this member. Must resolve to the same value on every enabled member of the toolset.

                                - `enabled: optional boolean or null`

                                  Whether this member is offered to the model. Default is per member, per the toolset's documentation. A member whose enabled resolves false is withheld from the served schema.

                              - `left_mouse_down: optional BetaBrowserLeftMouseDownConfig or null`

                                `left_mouse_down`'s config overrides.

                                - `defer_loading: optional boolean or null`

                                  Defer loading for this member. Must resolve to the same value on every enabled member of the toolset.

                                - `enabled: optional boolean or null`

                                  Whether this member is offered to the model. Default is per member, per the toolset's documentation. A member whose enabled resolves false is withheld from the served schema.

                              - `left_mouse_up: optional BetaBrowserLeftMouseUpConfig or null`

                                `left_mouse_up`'s config overrides.

                                - `defer_loading: optional boolean or null`

                                  Defer loading for this member. Must resolve to the same value on every enabled member of the toolset.

                                - `enabled: optional boolean or null`

                                  Whether this member is offered to the model. Default is per member, per the toolset's documentation. A member whose enabled resolves false is withheld from the served schema.

                              - `list_tabs: optional BetaBrowserListTabsConfig or null`

                                `list_tabs`'s config overrides.

                                - `defer_loading: optional boolean or null`

                                  Defer loading for this member. Must resolve to the same value on every enabled member of the toolset.

                                - `enabled: optional boolean or null`

                                  Whether this member is offered to the model. Default is per member, per the toolset's documentation. A member whose enabled resolves false is withheld from the served schema.

                              - `middle_click: optional BetaBrowserMiddleClickConfig or null`

                                `middle_click`'s config overrides.

                                - `defer_loading: optional boolean or null`

                                  Defer loading for this member. Must resolve to the same value on every enabled member of the toolset.

                                - `enabled: optional boolean or null`

                                  Whether this member is offered to the model. Default is per member, per the toolset's documentation. A member whose enabled resolves false is withheld from the served schema.

                              - `mouse_move: optional BetaBrowserMouseMoveConfig or null`

                                `mouse_move`'s config overrides.

                                - `defer_loading: optional boolean or null`

                                  Defer loading for this member. Must resolve to the same value on every enabled member of the toolset.

                                - `enabled: optional boolean or null`

                                  Whether this member is offered to the model. Default is per member, per the toolset's documentation. A member whose enabled resolves false is withheld from the served schema.

                              - `navigate: optional BetaBrowserNavigateConfig or null`

                                `navigate`'s config overrides.

                                - `defer_loading: optional boolean or null`

                                  Defer loading for this member. Must resolve to the same value on every enabled member of the toolset.

                                - `enabled: optional boolean or null`

                                  Whether this member is offered to the model. Default is per member, per the toolset's documentation. A member whose enabled resolves false is withheld from the served schema.

                              - `new_tab: optional BetaBrowserNewTabConfig or null`

                                `new_tab`'s config overrides.

                                - `defer_loading: optional boolean or null`

                                  Defer loading for this member. Must resolve to the same value on every enabled member of the toolset.

                                - `enabled: optional boolean or null`

                                  Whether this member is offered to the model. Default is per member, per the toolset's documentation. A member whose enabled resolves false is withheld from the served schema.

                              - `read_console: optional BetaBrowserReadConsoleConfig or null`

                                `read_console`'s config overrides.

                                - `defer_loading: optional boolean or null`

                                  Defer loading for this member. Must resolve to the same value on every enabled member of the toolset.

                                - `enabled: optional boolean or null`

                                  Whether this member is offered to the model. Default is per member, per the toolset's documentation. A member whose enabled resolves false is withheld from the served schema.

                              - `read_network: optional BetaBrowserReadNetworkConfig or null`

                                `read_network`'s config overrides.

                                - `defer_loading: optional boolean or null`

                                  Defer loading for this member. Must resolve to the same value on every enabled member of the toolset.

                                - `enabled: optional boolean or null`

                                  Whether this member is offered to the model. Default is per member, per the toolset's documentation. A member whose enabled resolves false is withheld from the served schema.

                              - `read_page: optional BetaBrowserReadPageConfig or null`

                                `read_page`'s config overrides.

                                - `defer_loading: optional boolean or null`

                                  Defer loading for this member. Must resolve to the same value on every enabled member of the toolset.

                                - `enabled: optional boolean or null`

                                  Whether this member is offered to the model. Default is per member, per the toolset's documentation. A member whose enabled resolves false is withheld from the served schema.

                              - `right_click: optional BetaBrowserRightClickConfig or null`

                                `right_click`'s config overrides.

                                - `defer_loading: optional boolean or null`

                                  Defer loading for this member. Must resolve to the same value on every enabled member of the toolset.

                                - `enabled: optional boolean or null`

                                  Whether this member is offered to the model. Default is per member, per the toolset's documentation. A member whose enabled resolves false is withheld from the served schema.

                              - `screenshot: optional BetaBrowserScreenshotConfig or null`

                                `screenshot`'s config overrides.

                                - `defer_loading: optional boolean or null`

                                  Defer loading for this member. Must resolve to the same value on every enabled member of the toolset.

                                - `enabled: optional boolean or null`

                                  Whether this member is offered to the model. Default is per member, per the toolset's documentation. A member whose enabled resolves false is withheld from the served schema.

                              - `scroll: optional BetaBrowserScrollConfig or null`

                                `scroll`'s config overrides.

                                - `defer_loading: optional boolean or null`

                                  Defer loading for this member. Must resolve to the same value on every enabled member of the toolset.

                                - `enabled: optional boolean or null`

                                  Whether this member is offered to the model. Default is per member, per the toolset's documentation. A member whose enabled resolves false is withheld from the served schema.

                              - `scroll_to: optional BetaBrowserScrollToConfig or null`

                                `scroll_to`'s config overrides.

                                - `defer_loading: optional boolean or null`

                                  Defer loading for this member. Must resolve to the same value on every enabled member of the toolset.

                                - `enabled: optional boolean or null`

                                  Whether this member is offered to the model. Default is per member, per the toolset's documentation. A member whose enabled resolves false is withheld from the served schema.

                              - `switch_tab: optional BetaBrowserSwitchTabConfig or null`

                                `switch_tab`'s config overrides.

                                - `defer_loading: optional boolean or null`

                                  Defer loading for this member. Must resolve to the same value on every enabled member of the toolset.

                                - `enabled: optional boolean or null`

                                  Whether this member is offered to the model. Default is per member, per the toolset's documentation. A member whose enabled resolves false is withheld from the served schema.

                              - `triple_click: optional BetaBrowserTripleClickConfig or null`

                                `triple_click`'s config overrides.

                                - `defer_loading: optional boolean or null`

                                  Defer loading for this member. Must resolve to the same value on every enabled member of the toolset.

                                - `enabled: optional boolean or null`

                                  Whether this member is offered to the model. Default is per member, per the toolset's documentation. A member whose enabled resolves false is withheld from the served schema.

                              - `wait: optional BetaBrowserWaitConfig or null`

                                `wait`'s config overrides.

                                - `defer_loading: optional boolean or null`

                                  Defer loading for this member. Must resolve to the same value on every enabled member of the toolset.

                                - `enabled: optional boolean or null`

                                  Whether this member is offered to the model. Default is per member, per the toolset's documentation. A member whose enabled resolves false is withheld from the served schema.

                              - `zoom: optional BetaBrowserZoomConfig or null`

                                `zoom`'s config overrides.

                                - `defer_loading: optional boolean or null`

                                  Defer loading for this member. Must resolve to the same value on every enabled member of the toolset.

                                - `enabled: optional boolean or null`

                                  Whether this member is offered to the model. Default is per member, per the toolset's documentation. A member whose enabled resolves false is withheld from the served schema.

                          - `BetaToolComputerUse20241022 object`

                            - `type: "computer_20241022"`

                            - `display_height_px: number`

                              The height of the display in pixels.

                              minimum: 1

                            - `display_width_px: number`

                              The width of the display in pixels.

                              minimum: 1

                            - `name: "computer"`

                              Name of the tool.

                              This is how the tool will be called by the model and in `tool_use` blocks.

                            - `allowed_callers: optional array of "direct" or "code_execution_20250825" or "code_execution_20260120" or "code_execution_20260521"`

                              - `"direct"`

                              - `"code_execution_20250825"`

                              - `"code_execution_20260120"`

                              - `"code_execution_20260521"`

                            - `cache_control: optional BetaCacheControlEphemeral or null`

                              Create a cache control breakpoint at this content block.

                            - `defer_loading: optional boolean`

                              If true, tool will not be included in initial system prompt. Only loaded when returned via tool_reference from tool search.

                            - `display_number: optional number or null`

                              The X11 display number (e.g. 0, 1) for the display.

                              minimum: 0

                            - `input_examples: optional array of map[unknown]`

                            - `strict: optional boolean`

                              When true, guarantees schema validation on tool names and inputs

                          - `BetaMemoryTool20250818 object`

                            - `type: "memory_20250818"`

                            - `name: "memory"`

                              Name of the tool.

                              This is how the tool will be called by the model and in `tool_use` blocks.

                            - `allowed_callers: optional array of "direct" or "code_execution_20250825" or "code_execution_20260120" or "code_execution_20260521"`

                              - `"direct"`

                              - `"code_execution_20250825"`

                              - `"code_execution_20260120"`

                              - `"code_execution_20260521"`

                            - `cache_control: optional BetaCacheControlEphemeral or null`

                              Create a cache control breakpoint at this content block.

                            - `defer_loading: optional boolean`

                              If true, tool will not be included in initial system prompt. Only loaded when returned via tool_reference from tool search.

                            - `input_examples: optional array of map[unknown]`

                            - `strict: optional boolean`

                              When true, guarantees schema validation on tool names and inputs

                          - `BetaToolComputerUse20250124 object`

                            - `type: "computer_20250124"`

                            - `display_height_px: number`

                              The height of the display in pixels.

                              minimum: 1

                            - `display_width_px: number`

                              The width of the display in pixels.

                              minimum: 1

                            - `name: "computer"`

                              Name of the tool.

                              This is how the tool will be called by the model and in `tool_use` blocks.

                            - `allowed_callers: optional array of "direct" or "code_execution_20250825" or "code_execution_20260120" or "code_execution_20260521"`

                              - `"direct"`

                              - `"code_execution_20250825"`

                              - `"code_execution_20260120"`

                              - `"code_execution_20260521"`

                            - `cache_control: optional BetaCacheControlEphemeral or null`

                              Create a cache control breakpoint at this content block.

                            - `defer_loading: optional boolean`

                              If true, tool will not be included in initial system prompt. Only loaded when returned via tool_reference from tool search.

                            - `display_number: optional number or null`

                              The X11 display number (e.g. 0, 1) for the display.

                              minimum: 0

                            - `input_examples: optional array of map[unknown]`

                            - `strict: optional boolean`

                              When true, guarantees schema validation on tool names and inputs

                          - `BetaToolTextEditor20241022 object`

                            - `type: "text_editor_20241022"`

                            - `name: "str_replace_editor"`

                              Name of the tool.

                              This is how the tool will be called by the model and in `tool_use` blocks.

                            - `allowed_callers: optional array of "direct" or "code_execution_20250825" or "code_execution_20260120" or "code_execution_20260521"`

                              - `"direct"`

                              - `"code_execution_20250825"`

                              - `"code_execution_20260120"`

                              - `"code_execution_20260521"`

                            - `cache_control: optional BetaCacheControlEphemeral or null`

                              Create a cache control breakpoint at this content block.

                            - `defer_loading: optional boolean`

                              If true, tool will not be included in initial system prompt. Only loaded when returned via tool_reference from tool search.

                            - `input_examples: optional array of map[unknown]`

                            - `strict: optional boolean`

                              When true, guarantees schema validation on tool names and inputs

                          - `BetaToolComputerUse20251124 object`

                            - `type: "computer_20251124"`

                            - `display_height_px: number`

                              The height of the display in pixels.

                              minimum: 1

                            - `display_width_px: number`

                              The width of the display in pixels.

                              minimum: 1

                            - `name: "computer"`

                              Name of the tool.

                              This is how the tool will be called by the model and in `tool_use` blocks.

                            - `allowed_callers: optional array of "direct" or "code_execution_20250825" or "code_execution_20260120" or "code_execution_20260521"`

                              - `"direct"`

                              - `"code_execution_20250825"`

                              - `"code_execution_20260120"`

                              - `"code_execution_20260521"`

                            - `cache_control: optional BetaCacheControlEphemeral or null`

                              Create a cache control breakpoint at this content block.

                            - `defer_loading: optional boolean`

                              If true, tool will not be included in initial system prompt. Only loaded when returned via tool_reference from tool search.

                            - `display_number: optional number or null`

                              The X11 display number (e.g. 0, 1) for the display.

                              minimum: 0

                            - `enable_zoom: optional boolean`

                              Whether to enable an action to take a zoomed-in screenshot of the screen.

                            - `input_examples: optional array of map[unknown]`

                            - `strict: optional boolean`

                              When true, guarantees schema validation on tool names and inputs

                          - `BetaComputerToolset20260801 object`

                            The computer toolset: a single `tools[]` entry (carrying no
                            `name`) that declares the computer tool family. The model is
                            served the family's tool with any members disabled via `configs`
                            removed from its schema. Every member is enabled by default, zoom
                            included. The single-tool options `display_number` and
                            `enable_zoom` are not fields of a toolset entry — it carries only
                            `type`, `configs`, and `cache_control`; zoom is controlled
                            via `configs.zoom.enabled`.

                            - `type: "computer_toolset_20260801"`

                            - `cache_control: optional BetaCacheControlEphemeral or null`

                              Create a cache control breakpoint at this content block.

                            - `configs: optional BetaComputerToolsetConfigs or null`

                              Sparse per-member overrides, keyed by member name. Absent, null, and {} are equivalent; a member's defaults apply wherever its key is absent.

                              - `type: optional BetaComputerTypeConfig or null`

                                `type`'s config overrides.

                                - `defer_loading: optional boolean or null`

                                  Defer loading for this member. Must resolve to the same value on every enabled member of the toolset.

                                - `enabled: optional boolean or null`

                                  Whether this member is offered to the model. Default is per member, per the toolset's documentation. A member whose enabled resolves false is withheld from the served schema.

                              - `cursor_position: optional BetaComputerCursorPositionConfig or null`

                                `cursor_position`'s config overrides.

                                - `defer_loading: optional boolean or null`

                                  Defer loading for this member. Must resolve to the same value on every enabled member of the toolset.

                                - `enabled: optional boolean or null`

                                  Whether this member is offered to the model. Default is per member, per the toolset's documentation. A member whose enabled resolves false is withheld from the served schema.

                              - `double_click: optional BetaComputerDoubleClickConfig or null`

                                `double_click`'s config overrides.

                                - `defer_loading: optional boolean or null`

                                  Defer loading for this member. Must resolve to the same value on every enabled member of the toolset.

                                - `enabled: optional boolean or null`

                                  Whether this member is offered to the model. Default is per member, per the toolset's documentation. A member whose enabled resolves false is withheld from the served schema.

                              - `hold_key: optional BetaComputerHoldKeyConfig or null`

                                `hold_key`'s config overrides.

                                - `defer_loading: optional boolean or null`

                                  Defer loading for this member. Must resolve to the same value on every enabled member of the toolset.

                                - `enabled: optional boolean or null`

                                  Whether this member is offered to the model. Default is per member, per the toolset's documentation. A member whose enabled resolves false is withheld from the served schema.

                              - `key: optional BetaComputerKeyConfig or null`

                                `key`'s config overrides.

                                - `defer_loading: optional boolean or null`

                                  Defer loading for this member. Must resolve to the same value on every enabled member of the toolset.

                                - `enabled: optional boolean or null`

                                  Whether this member is offered to the model. Default is per member, per the toolset's documentation. A member whose enabled resolves false is withheld from the served schema.

                              - `left_click: optional BetaComputerLeftClickConfig or null`

                                `left_click`'s config overrides.

                                - `defer_loading: optional boolean or null`

                                  Defer loading for this member. Must resolve to the same value on every enabled member of the toolset.

                                - `enabled: optional boolean or null`

                                  Whether this member is offered to the model. Default is per member, per the toolset's documentation. A member whose enabled resolves false is withheld from the served schema.

                              - `left_click_drag: optional BetaComputerLeftClickDragConfig or null`

                                `left_click_drag`'s config overrides.

                                - `defer_loading: optional boolean or null`

                                  Defer loading for this member. Must resolve to the same value on every enabled member of the toolset.

                                - `enabled: optional boolean or null`

                                  Whether this member is offered to the model. Default is per member, per the toolset's documentation. A member whose enabled resolves false is withheld from the served schema.

                              - `left_mouse_down: optional BetaComputerLeftMouseDownConfig or null`

                                `left_mouse_down`'s config overrides.

                                - `defer_loading: optional boolean or null`

                                  Defer loading for this member. Must resolve to the same value on every enabled member of the toolset.

                                - `enabled: optional boolean or null`

                                  Whether this member is offered to the model. Default is per member, per the toolset's documentation. A member whose enabled resolves false is withheld from the served schema.

                              - `left_mouse_up: optional BetaComputerLeftMouseUpConfig or null`

                                `left_mouse_up`'s config overrides.

                                - `defer_loading: optional boolean or null`

                                  Defer loading for this member. Must resolve to the same value on every enabled member of the toolset.

                                - `enabled: optional boolean or null`

                                  Whether this member is offered to the model. Default is per member, per the toolset's documentation. A member whose enabled resolves false is withheld from the served schema.

                              - `middle_click: optional BetaComputerMiddleClickConfig or null`

                                `middle_click`'s config overrides.

                                - `defer_loading: optional boolean or null`

                                  Defer loading for this member. Must resolve to the same value on every enabled member of the toolset.

                                - `enabled: optional boolean or null`

                                  Whether this member is offered to the model. Default is per member, per the toolset's documentation. A member whose enabled resolves false is withheld from the served schema.

                              - `mouse_move: optional BetaComputerMouseMoveConfig or null`

                                `mouse_move`'s config overrides.

                                - `defer_loading: optional boolean or null`

                                  Defer loading for this member. Must resolve to the same value on every enabled member of the toolset.

                                - `enabled: optional boolean or null`

                                  Whether this member is offered to the model. Default is per member, per the toolset's documentation. A member whose enabled resolves false is withheld from the served schema.

                              - `right_click: optional BetaComputerRightClickConfig or null`

                                `right_click`'s config overrides.

                                - `defer_loading: optional boolean or null`

                                  Defer loading for this member. Must resolve to the same value on every enabled member of the toolset.

                                - `enabled: optional boolean or null`

                                  Whether this member is offered to the model. Default is per member, per the toolset's documentation. A member whose enabled resolves false is withheld from the served schema.

                              - `screenshot: optional BetaComputerScreenshotConfig or null`

                                `screenshot`'s config overrides.

                                - `defer_loading: optional boolean or null`

                                  Defer loading for this member. Must resolve to the same value on every enabled member of the toolset.

                                - `enabled: optional boolean or null`

                                  Whether this member is offered to the model. Default is per member, per the toolset's documentation. A member whose enabled resolves false is withheld from the served schema.

                              - `scroll: optional BetaComputerScrollConfig or null`

                                `scroll`'s config overrides.

                                - `defer_loading: optional boolean or null`

                                  Defer loading for this member. Must resolve to the same value on every enabled member of the toolset.

                                - `enabled: optional boolean or null`

                                  Whether this member is offered to the model. Default is per member, per the toolset's documentation. A member whose enabled resolves false is withheld from the served schema.

                              - `triple_click: optional BetaComputerTripleClickConfig or null`

                                `triple_click`'s config overrides.

                                - `defer_loading: optional boolean or null`

                                  Defer loading for this member. Must resolve to the same value on every enabled member of the toolset.

                                - `enabled: optional boolean or null`

                                  Whether this member is offered to the model. Default is per member, per the toolset's documentation. A member whose enabled resolves false is withheld from the served schema.

                              - `wait: optional BetaComputerWaitConfig or null`

                                `wait`'s config overrides.

                                - `defer_loading: optional boolean or null`

                                  Defer loading for this member. Must resolve to the same value on every enabled member of the toolset.

                                - `enabled: optional boolean or null`

                                  Whether this member is offered to the model. Default is per member, per the toolset's documentation. A member whose enabled resolves false is withheld from the served schema.

                              - `zoom: optional BetaComputerZoomConfig or null`

                                `zoom`'s config overrides.

                                - `defer_loading: optional boolean or null`

                                  Defer loading for this member. Must resolve to the same value on every enabled member of the toolset.

                                - `enabled: optional boolean or null`

                                  Whether this member is offered to the model. Default is per member, per the toolset's documentation. A member whose enabled resolves false is withheld from the served schema.

                          - `BetaToolTextEditor20250124 object`

                            - `type: "text_editor_20250124"`

                            - `name: "str_replace_editor"`

                              Name of the tool.

                              This is how the tool will be called by the model and in `tool_use` blocks.

                            - `allowed_callers: optional array of "direct" or "code_execution_20250825" or "code_execution_20260120" or "code_execution_20260521"`

                              - `"direct"`

                              - `"code_execution_20250825"`

                              - `"code_execution_20260120"`

                              - `"code_execution_20260521"`

                            - `cache_control: optional BetaCacheControlEphemeral or null`

                              Create a cache control breakpoint at this content block.

                            - `defer_loading: optional boolean`

                              If true, tool will not be included in initial system prompt. Only loaded when returned via tool_reference from tool search.

                            - `input_examples: optional array of map[unknown]`

                            - `strict: optional boolean`

                              When true, guarantees schema validation on tool names and inputs

                          - `BetaToolTextEditor20250429 object`

                            - `type: "text_editor_20250429"`

                            - `name: "str_replace_based_edit_tool"`

                              Name of the tool.

                              This is how the tool will be called by the model and in `tool_use` blocks.

                            - `allowed_callers: optional array of "direct" or "code_execution_20250825" or "code_execution_20260120" or "code_execution_20260521"`

                              - `"direct"`

                              - `"code_execution_20250825"`

                              - `"code_execution_20260120"`

                              - `"code_execution_20260521"`

                            - `cache_control: optional BetaCacheControlEphemeral or null`

                              Create a cache control breakpoint at this content block.

                            - `defer_loading: optional boolean`

                              If true, tool will not be included in initial system prompt. Only loaded when returned via tool_reference from tool search.

                            - `input_examples: optional array of map[unknown]`

                            - `strict: optional boolean`

                              When true, guarantees schema validation on tool names and inputs

                          - `BetaToolTextEditor20250728 object`

                            - `type: "text_editor_20250728"`

                            - `name: "str_replace_based_edit_tool"`

                              Name of the tool.

                              This is how the tool will be called by the model and in `tool_use` blocks.

                            - `allowed_callers: optional array of "direct" or "code_execution_20250825" or "code_execution_20260120" or "code_execution_20260521"`

                              - `"direct"`

                              - `"code_execution_20250825"`

                              - `"code_execution_20260120"`

                              - `"code_execution_20260521"`

                            - `cache_control: optional BetaCacheControlEphemeral or null`

                              Create a cache control breakpoint at this content block.

                            - `defer_loading: optional boolean`

                              If true, tool will not be included in initial system prompt. Only loaded when returned via tool_reference from tool search.

                            - `input_examples: optional array of map[unknown]`

                            - `max_characters: optional number or null`

                              Maximum number of characters to display when viewing a file. If not specified, defaults to displaying the full file.

                              minimum: 1

                            - `strict: optional boolean`

                              When true, guarantees schema validation on tool names and inputs

                          - `BetaWebSearchTool20250305 object`

                            - `type: "web_search_20250305"`

                            - `name: "web_search"`

                              Name of the tool.

                              This is how the tool will be called by the model and in `tool_use` blocks.

                            - `allowed_callers: optional array of "direct" or "code_execution_20250825" or "code_execution_20260120" or "code_execution_20260521"`

                              - `"direct"`

                              - `"code_execution_20250825"`

                              - `"code_execution_20260120"`

                              - `"code_execution_20260521"`

                            - `allowed_domains: optional array of string or null`

                              If provided, only these domains will be included in results. Cannot be used alongside `blocked_domains`.

                            - `blocked_domains: optional array of string or null`

                              If provided, these domains will never appear in results. Cannot be used alongside `allowed_domains`.

                            - `cache_control: optional BetaCacheControlEphemeral or null`

                              Create a cache control breakpoint at this content block.

                            - `defer_loading: optional boolean`

                              If true, tool will not be included in initial system prompt. Only loaded when returned via tool_reference from tool search.

                            - `max_uses: optional number or null`

                              Maximum number of times the tool can be used in the API request.

                              minimum: 1

                            - `strict: optional boolean`

                              When true, guarantees schema validation on tool names and inputs

                            - `user_location: optional BetaUserLocation or null`

                              Parameters for the user's location. Used to provide more relevant search results.

                              - `type: "approximate"`

                              - `city: optional string or null`

                                The city of the user.

                                minLength: 1, maxLength: 255

                              - `country: optional string or null`

                                The two letter [ISO country code](https://en.wikipedia.org/wiki/ISO_3166-1_alpha-2) of the user.

                                minLength: 2, maxLength: 2

                              - `region: optional string or null`

                                The region of the user.

                                minLength: 1, maxLength: 255

                              - `timezone: optional string or null`

                                The [IANA timezone](https://nodatime.org/TimeZones) of the user.

                                minLength: 1, maxLength: 255

                          - `BetaWebFetchTool20250910 object`

                            - `type: "web_fetch_20250910"`

                            - `name: "web_fetch"`

                              Name of the tool.

                              This is how the tool will be called by the model and in `tool_use` blocks.

                            - `allowed_callers: optional array of "direct" or "code_execution_20250825" or "code_execution_20260120" or "code_execution_20260521"`

                              - `"direct"`

                              - `"code_execution_20250825"`

                              - `"code_execution_20260120"`

                              - `"code_execution_20260521"`

                            - `allowed_domains: optional array of string or null`

                              List of domains to allow fetching from

                            - `blocked_domains: optional array of string or null`

                              List of domains to block fetching from

                            - `cache_control: optional BetaCacheControlEphemeral or null`

                              Create a cache control breakpoint at this content block.

                            - `citations: optional BetaCitationsConfigParam or null`

                              Citations configuration for fetched documents. Citations are disabled by default.

                              - `enabled: optional boolean`

                            - `defer_loading: optional boolean`

                              If true, tool will not be included in initial system prompt. Only loaded when returned via tool_reference from tool search.

                            - `max_content_tokens: optional number or null`

                              Maximum number of tokens used by including web page text content in the context. The limit is approximate and does not apply to binary content such as PDFs.

                              minimum: 1

                            - `max_uses: optional number or null`

                              Maximum number of times the tool can be used in the API request.

                              minimum: 1

                            - `strict: optional boolean`

                              When true, guarantees schema validation on tool names and inputs

                            - `url_sources: optional BetaWebFetchURLSources or null`

                              Which sources contribute to the set of URLs the tool may fetch. Omitted means every source.

                              - `client_tool_results: optional BetaWebFetchURLSourceAll or BetaWebFetchURLSourceNone or BetaWebFetchURLSourceOnly or BetaWebFetchURLSourceExcept`

                                Which client tools' results contribute fetchable URLs: "all", "none", or an only or except list of client tool names from tools[].

                                - `BetaWebFetchURLSourceAll object`

                                  The `url_sources` variant under which a source contributes in
                                  full: every result of the tool filter's source, or all user input.

                                  - `type: "all"`

                                - `BetaWebFetchURLSourceNone object`

                                  The `url_sources` variant under which a source contributes nothing:
                                  no result of the tool filter's source, or no user input.

                                  - `type: "none"`

                                - `BetaWebFetchURLSourceOnly object`

                                  The tool filter variant under which only the named tools' results
                                  contribute.

                                  - `type: "only"`

                                  - `tools: array of BetaWebFetchURLSourceToolReference`

                                    - `type: "tool_reference"`

                                    - `name: string`

                                - `BetaWebFetchURLSourceExcept object`

                                  The tool filter variant under which every result but the named
                                  tools' contributes.

                                  - `type: "except"`

                                  - `tools: array of BetaWebFetchURLSourceToolReference`

                                    - `type: "tool_reference"`

                                    - `name: string`

                              - `server_tool_results: optional BetaWebFetchURLSourceAll or BetaWebFetchURLSourceNone or BetaWebFetchURLSourceOnly or BetaWebFetchURLSourceExcept`

                                Which server tools' results contribute fetchable URLs: "all", "none", or an only or except list of server tool names from tools[]; only web_search and web_fetch results ever contribute.

                                - `BetaWebFetchURLSourceAll object`

                                  The `url_sources` variant under which a source contributes in
                                  full: every result of the tool filter's source, or all user input.

                                - `BetaWebFetchURLSourceNone object`

                                  The `url_sources` variant under which a source contributes nothing:
                                  no result of the tool filter's source, or no user input.

                                - `BetaWebFetchURLSourceOnly object`

                                  The tool filter variant under which only the named tools' results
                                  contribute.

                                - `BetaWebFetchURLSourceExcept object`

                                  The tool filter variant under which every result but the named
                                  tools' contributes.

                              - `user_input: optional BetaWebFetchURLSourceAll or BetaWebFetchURLSourceNone`

                                Whether URLs in user messages are fetchable: "all" or "none".

                                - `BetaWebFetchURLSourceAll object`

                                  The `url_sources` variant under which a source contributes in
                                  full: every result of the tool filter's source, or all user input.

                                - `BetaWebFetchURLSourceNone object`

                                  The `url_sources` variant under which a source contributes nothing:
                                  no result of the tool filter's source, or no user input.

                          - `BetaWebSearchTool20260209 object`

                            - `type: "web_search_20260209"`

                            - `name: "web_search"`

                              Name of the tool.

                              This is how the tool will be called by the model and in `tool_use` blocks.

                            - `allowed_callers: optional array of "direct" or "code_execution_20250825" or "code_execution_20260120" or "code_execution_20260521"`

                              - `"direct"`

                              - `"code_execution_20250825"`

                              - `"code_execution_20260120"`

                              - `"code_execution_20260521"`

                            - `allowed_domains: optional array of string or null`

                              If provided, only these domains will be included in results. Cannot be used alongside `blocked_domains`.

                            - `blocked_domains: optional array of string or null`

                              If provided, these domains will never appear in results. Cannot be used alongside `allowed_domains`.

                            - `cache_control: optional BetaCacheControlEphemeral or null`

                              Create a cache control breakpoint at this content block.

                            - `defer_loading: optional boolean`

                              If true, tool will not be included in initial system prompt. Only loaded when returned via tool_reference from tool search.

                            - `max_uses: optional number or null`

                              Maximum number of times the tool can be used in the API request.

                              minimum: 1

                            - `strict: optional boolean`

                              When true, guarantees schema validation on tool names and inputs

                            - `user_location: optional BetaUserLocation or null`

                              Parameters for the user's location. Used to provide more relevant search results.

                          - `BetaWebFetchTool20260209 object`

                            - `type: "web_fetch_20260209"`

                            - `name: "web_fetch"`

                              Name of the tool.

                              This is how the tool will be called by the model and in `tool_use` blocks.

                            - `allowed_callers: optional array of "direct" or "code_execution_20250825" or "code_execution_20260120" or "code_execution_20260521"`

                              - `"direct"`

                              - `"code_execution_20250825"`

                              - `"code_execution_20260120"`

                              - `"code_execution_20260521"`

                            - `allowed_domains: optional array of string or null`

                              List of domains to allow fetching from

                            - `blocked_domains: optional array of string or null`

                              List of domains to block fetching from

                            - `cache_control: optional BetaCacheControlEphemeral or null`

                              Create a cache control breakpoint at this content block.

                            - `citations: optional BetaCitationsConfigParam or null`

                              Citations configuration for fetched documents. Citations are disabled by default.

                            - `defer_loading: optional boolean`

                              If true, tool will not be included in initial system prompt. Only loaded when returned via tool_reference from tool search.

                            - `max_content_tokens: optional number or null`

                              Maximum number of tokens used by including web page text content in the context. The limit is approximate and does not apply to binary content such as PDFs.

                              minimum: 1

                            - `max_uses: optional number or null`

                              Maximum number of times the tool can be used in the API request.

                              minimum: 1

                            - `strict: optional boolean`

                              When true, guarantees schema validation on tool names and inputs

                            - `url_sources: optional BetaWebFetchURLSources or null`

                              Which sources contribute to the set of URLs the tool may fetch. Omitted means every source.

                          - `BetaWebFetchTool20260309 object`

                            Web fetch tool with use_cache parameter for bypassing cached content.

                            - `type: "web_fetch_20260309"`

                            - `name: "web_fetch"`

                              Name of the tool.

                              This is how the tool will be called by the model and in `tool_use` blocks.

                            - `allowed_callers: optional array of "direct" or "code_execution_20250825" or "code_execution_20260120" or "code_execution_20260521"`

                              - `"direct"`

                              - `"code_execution_20250825"`

                              - `"code_execution_20260120"`

                              - `"code_execution_20260521"`

                            - `allowed_domains: optional array of string or null`

                              List of domains to allow fetching from

                            - `blocked_domains: optional array of string or null`

                              List of domains to block fetching from

                            - `cache_control: optional BetaCacheControlEphemeral or null`

                              Create a cache control breakpoint at this content block.

                            - `citations: optional BetaCitationsConfigParam or null`

                              Citations configuration for fetched documents. Citations are disabled by default.

                            - `defer_loading: optional boolean`

                              If true, tool will not be included in initial system prompt. Only loaded when returned via tool_reference from tool search.

                            - `max_content_tokens: optional number or null`

                              Maximum number of tokens used by including web page text content in the context. The limit is approximate and does not apply to binary content such as PDFs.

                              minimum: 1

                            - `max_uses: optional number or null`

                              Maximum number of times the tool can be used in the API request.

                              minimum: 1

                            - `strict: optional boolean`

                              When true, guarantees schema validation on tool names and inputs

                            - `url_sources: optional BetaWebFetchURLSources or null`

                              Which sources contribute to the set of URLs the tool may fetch. Omitted means every source.

                            - `use_cache: optional boolean`

                              Whether to use cached content. Set to false to bypass the cache and fetch fresh content. Only set to false when the user explicitly requests fresh content or when fetching rapidly-changing sources.

                          - `BetaWebSearchTool20260318 object`

                            - `type: "web_search_20260318"`

                            - `name: "web_search"`

                              Name of the tool.

                              This is how the tool will be called by the model and in `tool_use` blocks.

                            - `allowed_callers: optional array of "direct" or "code_execution_20250825" or "code_execution_20260120" or "code_execution_20260521"`

                              - `"direct"`

                              - `"code_execution_20250825"`

                              - `"code_execution_20260120"`

                              - `"code_execution_20260521"`

                            - `allowed_domains: optional array of string or null`

                              If provided, only these domains will be included in results. Cannot be used alongside `blocked_domains`.

                            - `blocked_domains: optional array of string or null`

                              If provided, these domains will never appear in results. Cannot be used alongside `allowed_domains`.

                            - `cache_control: optional BetaCacheControlEphemeral or null`

                              Create a cache control breakpoint at this content block.

                            - `defer_loading: optional boolean`

                              If true, tool will not be included in initial system prompt. Only loaded when returned via tool_reference from tool search.

                            - `max_uses: optional number or null`

                              Maximum number of times the tool can be used in the API request.

                              minimum: 1

                            - `response_inclusion: optional "full" or "excluded"`

                              How this tool's result blocks appear in the API response when the result was consumed by a completed code_execution call in the same turn. 'full' returns the complete content (default). 'excluded' drops the nested server_tool_use and result block pair entirely. Results from direct calls, or from code_execution calls that paused before completing, are always returned in full so they can be sent back on the next turn.

                              - `"full"`

                              - `"excluded"`

                            - `strict: optional boolean`

                              When true, guarantees schema validation on tool names and inputs

                            - `user_location: optional BetaUserLocation or null`

                              Parameters for the user's location. Used to provide more relevant search results.

                          - `BetaWebFetchTool20260318 object`

                            - `type: "web_fetch_20260318"`

                            - `name: "web_fetch"`

                              Name of the tool.

                              This is how the tool will be called by the model and in `tool_use` blocks.

                            - `allowed_callers: optional array of "direct" or "code_execution_20250825" or "code_execution_20260120" or "code_execution_20260521"`

                              - `"direct"`

                              - `"code_execution_20250825"`

                              - `"code_execution_20260120"`

                              - `"code_execution_20260521"`

                            - `allowed_domains: optional array of string or null`

                              List of domains to allow fetching from

                            - `blocked_domains: optional array of string or null`

                              List of domains to block fetching from

                            - `cache_control: optional BetaCacheControlEphemeral or null`

                              Create a cache control breakpoint at this content block.

                            - `citations: optional BetaCitationsConfigParam or null`

                              Citations configuration for fetched documents. Citations are disabled by default.

                            - `defer_loading: optional boolean`

                              If true, tool will not be included in initial system prompt. Only loaded when returned via tool_reference from tool search.

                            - `max_content_tokens: optional number or null`

                              Maximum number of tokens used by including web page text content in the context. The limit is approximate and does not apply to binary content such as PDFs.

                              minimum: 1

                            - `max_uses: optional number or null`

                              Maximum number of times the tool can be used in the API request.

                              minimum: 1

                            - `response_inclusion: optional "full" or "excluded"`

                              How this tool's result blocks appear in the API response when the result was consumed by a completed code_execution call in the same turn. 'full' returns the complete content (default). 'excluded' drops the nested server_tool_use and result block pair entirely. Results from direct calls, or from code_execution calls that paused before completing, are always returned in full so they can be sent back on the next turn.

                              - `"full"`

                              - `"excluded"`

                            - `strict: optional boolean`

                              When true, guarantees schema validation on tool names and inputs

                            - `url_sources: optional BetaWebFetchURLSources or null`

                              Which sources contribute to the set of URLs the tool may fetch. Omitted means every source.

                            - `use_cache: optional boolean`

                              Whether to use cached content. Set to false to bypass the cache and fetch fresh content. Only set to false when the user explicitly requests fresh content or when fetching rapidly-changing sources.

                          - `BetaAdvisorTool20260301 object`

                            - `type: "advisor_20260301"`

                            - `model: Model`

                              The model that will complete your prompt.

                              See [models](https://docs.anthropic.com/en/docs/models-overview) for additional details and options.

                              - `"claude-opus-5-6"`

                                Powerful intelligence for coding, knowledge work, and long-running agents

                              - `"claude-sonnet-5-6"`

                                Efficient model for coding and agents

                              - `"claude-fable-5-2"`

                                Built for the most ambitious work in coding, enterprise workflows, and the sciences

                              - `"claude-mythos-5-2"`

                                Built for the most demanding cybersecurity and life sciences research, available through verification programs

                              - `"claude-haiku-5-5"`

                                Fastest model for high-volume, real-time tasks

                              - `"claude-sonnet-5-5"`

                                Efficient model for coding and agents

                              - `"claude-fable-5-1"`

                                Frontier intelligence for ambitious tasks across coding, scientific discovery, and enterprise workflows

                              - `"claude-opus-5-5"`

                                Powerful intelligence for coding, knowledge work, and long-running agents

                              - `"claude-mythos-5-1"`

                                Our most capable model for cybersecurity and biology research, available through trusted access programs

                              - `"claude-sonnet-5"`

                                Efficient model for coding and agents

                              - `"claude-fable-5"`

                                Next generation of intelligence for the hardest knowledge work and coding problems

                              - `"claude-mythos-5"`

                                Most capable model for cybersecurity and biology research

                              - `"claude-opus-5"`

                                Powerful intelligence for long-running agents and coding

                              - `"claude-opus-4-8"`

                                Powerful intelligence for long-running agents and coding

                              - `"claude-opus-4-7"`

                                Powerful intelligence for long-running agents and coding

                              - `"claude-opus-4-6"`

                                Powerful intelligence for long-running agents and coding

                              - `"claude-sonnet-4-6"`

                                Best combination of speed and intelligence

                              - `"claude-haiku-4-5"`

                              - `"claude-haiku-4-5-20251001"`

                              - `"claude-opus-4-5"`

                                **Deprecated**: Will reach end-of-life on January 22, 2027. Please migrate to claude-opus-5-5. Visit https://docs.anthropic.com/en/docs/resources/model-deprecations for more information.

                                Powerful intelligence for long-running agents and coding

                              - `"claude-opus-4-5-20251101"`

                                **Deprecated**: Will reach end-of-life on January 22, 2027. Please migrate to claude-opus-5-5. Visit https://docs.anthropic.com/en/docs/resources/model-deprecations for more information.

                                Powerful intelligence for long-running agents and coding

                              - `string`

                            - `name: "advisor"`

                              Name of the tool.

                              This is how the tool will be called by the model and in `tool_use` blocks.

                            - `allowed_callers: optional array of "direct" or "code_execution_20250825" or "code_execution_20260120" or "code_execution_20260521"`

                              - `"direct"`

                              - `"code_execution_20250825"`

                              - `"code_execution_20260120"`

                              - `"code_execution_20260521"`

                            - `cache_control: optional BetaCacheControlEphemeral or null`

                              Create a cache control breakpoint at this content block.

                            - `caching: optional BetaCacheControlEphemeral or null`

                              Caching for the advisor's own prompt. When set, each advisor call writes a cache entry at the given TTL so subsequent calls in the same conversation read the stable prefix. When omitted, the advisor prompt is not cached.

                            - `defer_loading: optional boolean`

                              If true, tool will not be included in initial system prompt. Only loaded when returned via tool_reference from tool search.

                            - `max_tokens: optional number or null`

                              Bounds the advisor's total output (thinking + text) per call. When the advisor hits this cap, the returned advisor_result or advisor_redacted_result block carries stop_reason='max_tokens', and a truncation note is appended to the advice text the worker model sees (inside the encrypted blob in redacted mode). When set, the API also passes the advisor its remaining-token budget, so the advisor shapes its output toward the cap. When omitted, the advisor model's default output cap applies and the API doesn't pass a budget.

                              minimum: 1024

                            - `max_uses: optional number or null`

                              Maximum number of times the tool can be used in the API request.

                              minimum: 1

                            - `strict: optional boolean`

                              When true, guarantees schema validation on tool names and inputs

                          - `BetaToolSearchToolBM25_20251119 object`

                            - `type: "tool_search_tool_bm25_20251119" or "tool_search_tool_bm25"`

                              - `"tool_search_tool_bm25_20251119"`

                              - `"tool_search_tool_bm25"`

                            - `name: "tool_search_tool_bm25"`

                              Name of the tool.

                              This is how the tool will be called by the model and in `tool_use` blocks.

                            - `allowed_callers: optional array of "direct" or "code_execution_20250825" or "code_execution_20260120" or "code_execution_20260521"`

                              - `"direct"`

                              - `"code_execution_20250825"`

                              - `"code_execution_20260120"`

                              - `"code_execution_20260521"`

                            - `cache_control: optional BetaCacheControlEphemeral or null`

                              Create a cache control breakpoint at this content block.

                            - `defer_loading: optional boolean`

                              If true, tool will not be included in initial system prompt. Only loaded when returned via tool_reference from tool search.

                            - `strict: optional boolean`

                              When true, guarantees schema validation on tool names and inputs

                          - `BetaToolSearchToolRegex20251119 object`

                            - `type: "tool_search_tool_regex_20251119" or "tool_search_tool_regex"`

                              - `"tool_search_tool_regex_20251119"`

                              - `"tool_search_tool_regex"`

                            - `name: "tool_search_tool_regex"`

                              Name of the tool.

                              This is how the tool will be called by the model and in `tool_use` blocks.

                            - `allowed_callers: optional array of "direct" or "code_execution_20250825" or "code_execution_20260120" or "code_execution_20260521"`

                              - `"direct"`

                              - `"code_execution_20250825"`

                              - `"code_execution_20260120"`

                              - `"code_execution_20260521"`

                            - `cache_control: optional BetaCacheControlEphemeral or null`

                              Create a cache control breakpoint at this content block.

                            - `defer_loading: optional boolean`

                              If true, tool will not be included in initial system prompt. Only loaded when returned via tool_reference from tool search.

                            - `strict: optional boolean`

                              When true, guarantees schema validation on tool names and inputs

                          - `BetaMCPToolset object`

                            Configuration for a group of tools from an MCP server.

                            Allows configuring enabled status and defer_loading for all tools
                            from an MCP server, with optional per-tool overrides.

                            - `type: "mcp_toolset"`

                            - `mcp_server_name: string`

                              Name of the MCP server to configure tools for

                              minLength: 1, maxLength: 255

                            - `cache_control: optional BetaCacheControlEphemeral or null`

                              Create a cache control breakpoint at this content block.

                            - `configs: optional map[BetaMCPToolConfig] or null`

                              Configuration overrides for specific tools, keyed by tool name

                              - `defer_loading: optional boolean`

                              - `enabled: optional boolean`

                            - `default_config: optional BetaMCPToolDefaultConfig`

                              Default configuration applied to all tools from this server

                              - `defer_loading: optional boolean`

                              - `enabled: optional boolean`

                            - `tools: optional array of BetaMCPToolParam or null`

                              The server's tool listing, pinned: when present, the server is not asked for its tools before sampling and exactly these entries, with `default_config` and `configs` applied, are the toolset's tools. Copy it from the `mcp_tool_listing` block of an earlier response.

                              - `input_schema: map[unknown]`

                                The tool's input schema as the MCP server lists it, verbatim.

                              - `name: string`

                                The tool's name as the MCP server lists it (not prefixed with the server name).

                                minLength: 1

                              - `description: optional string or null`

                                The tool's description as the MCP server lists it.

                          - `BetaWaitTool20261101 object`

                            The tool that the model calls when it has nothing to do until a running
                            tool call has a result.

                            Declare it from the first request of a conversation, so that `tools` does not
                            change midway. A request must declare it once `messages` holds a `tool_result`
                            whose `status` is `running`, or a later result for the same call.

                            The API does not wait. After a `wait` call, send your next request when a
                            result is ready, or when any `timeout_seconds` in the `wait` call's input or
                            your `max_wait_seconds` has passed. In that request, answer the `wait` call
                            with a `tool_result` of its own, and send each ready result as a `tool_result`
                            with the `tool_use_id` of the call that it belongs to.

                            - `type: "wait_20261101"`

                            - `name: "wait"`

                              Name of the tool.

                              This is how the tool will be called by the model and in `tool_use` blocks.

                            - `cache_control: optional BetaCacheControlEphemeral or null`

                              Create a cache control breakpoint at this content block.

                            - `max_wait_seconds: optional number`

                              The longest that one wait may last, in seconds. The model is told this limit. The API does not enforce it, so your code must end the wait.

                              minimum: 1, maximum: 86400

                  - `BetaResponseToolRemovalBlock object`

                    An entry of a `compaction` block's `tool_changes`: a tool of the
                    request's `tools` (or an MCP tool or toolset) that the compacted range
                    withdrew. Send it back unchanged.

                    - `type: "tool_removal"`

                      default: tool_removal

                    - `tool: BetaResponseToolChangeToolReference or BetaResponseToolChangeMCPToolReference or BetaResponseToolChangeMCPToolsetReference`

                      A reference to the withdrawn `tools` entry, MCP tool or MCP toolset.

                      - `BetaResponseToolChangeToolReference object`

                        Reference to a single tool, by the name the model uses to call it, as
                        a `compaction` block's `tool_changes` entry reports it: a tool
                        declared in `tools` or defined by an earlier `tool_addition` block.
                        Send it back unchanged with the block.

                      - `BetaResponseToolChangeMCPToolReference object`

                        Reference to a single MCP tool, by its server and its name on that
                        server, as a `compaction` block's `tool_changes` entry reports it.
                        Send it back unchanged with the block.

                      - `BetaResponseToolChangeMCPToolsetReference object`

                        Reference to every tool in the named MCP server's toolset, as a
                        `compaction` block's `tool_changes` entry reports it. Send it back
                        unchanged with the block.

              - `BetaFallbackBlock object`

                Marks the point in `content` where one model's output gives way to the next.

                One block appears per hop where a preceding model actually ran this turn and
                declined. A turn where no preceding model ran and declined has no such
                boundary and carries no block — the signal for whether a fallback model
                served the response is the presence of a `fallback_message` entry in
                `usage.iterations`, not this block.

                The block is treated like a server-tool content block for streaming: it
                arrives via the standard `content_block_start` / `content_block_stop`
                pair and carries no deltas.

                - `type: "fallback"`

                  default: fallback

                - `from: BetaFallbackInfo`

                  The model whose output ends at this point — the model that declined at this hop. When the declining hop is the requested model, its `model` echoes the top-level `model` string the caller sent (alias or canonical); when the declining hop is a fallback model, its `model` is that model's canonical id.

                  - `model: Model`

                    The model that will complete your prompt.

                    See [models](https://docs.anthropic.com/en/docs/models-overview) for additional details and options.

                - `to: BetaFallbackInfo`

                  The fallback model producing the content that follows this block. Its `model` is always the canonical id.

                - `trigger: BetaFallbackRefusalTrigger`

                  What caused the `from` model to hand over at this hop.

                  - `type: "refusal"`

                    default: refusal

                  - `category: "cyber" or "bio" or "frontier_llm" or 3 more or null`

                    The policy category that triggered the `from` model's refusal at this hop. `null` when the refusal doesn't map to a named category. Same vocabulary as `stop_details.category`.

                    - `"cyber"`

                      The request could enable cyber harm, such as malware or exploit development. Benign cybersecurity work can also trigger this category.

                    - `"bio"`

                      The request could enable biological harm, such as dangerous lab methods. Beneficial life sciences work can also trigger this category.

                    - `"frontier_llm"`

                      The request may involve work that could speed up frontier AI development. Adjacent AI research work can also trigger this category.

                    - `"reasoning_extraction"`

                      The request asks the model to reproduce its internal reasoning in the response text. To get reasoning in a structured form instead, use [adaptive thinking](https://platform.claude.com/docs/en/build-with-claude/adaptive-thinking?sdk=http).

                    - `"general_harms"`

                      The request could be related to an area that was determined as harmful. Benign work might sometimes trigger this category.

                    - `"cryptanalysis"`

                      The request could help with research aimed at breaking widely used cryptography deployed in real-world systems, including legacy or deprecated schemes, or at solving the math problems that this cryptography relies on. Benign math and cybersecurity work can also trigger this category.

              - `BetaMCPToolListingBlock object`

                The tool listing the server fetched from an MCP server while producing
                this response. Send the assistant message back unchanged, this block
                included, so later requests use this listing instead of asking the MCP
                server again.

                - `type: "mcp_tool_listing"`

                  default: mcp_tool_listing

                - `mcp_server_name: string`

                - `tools: array of BetaMCPTool`

                  - `input_schema: map[unknown]`

                  - `name: string`

                  - `description: optional string`

            - `context_management: BetaContextManagementResponse or null`

              Context management response.

              Information about context management strategies applied during the request.

              - `applied_edits: array of BetaClearToolUses20250919EditResponse or BetaClearThinking20251015EditResponse`

                List of context management edits that were applied.

                - `BetaClearToolUses20250919EditResponse object`

                  - `type: "clear_tool_uses_20250919"`

                    The type of context management edit applied.

                    default: clear_tool_uses_20250919

                  - `cleared_input_tokens: number`

                    Number of input tokens cleared by this edit.

                    minimum: 0

                  - `cleared_tool_uses: number`

                    Number of tool uses that were cleared.

                    minimum: 0

                - `BetaClearThinking20251015EditResponse object`

                  - `type: "clear_thinking_20251015"`

                    The type of context management edit applied.

                    default: clear_thinking_20251015

                  - `cleared_input_tokens: number`

                    Number of input tokens cleared by this edit.

                    minimum: 0

                  - `cleared_thinking_turns: number`

                    Number of thinking turns that were cleared.

                    minimum: 0

            - `diagnostics: BetaDiagnostics or null`

              Request-level diagnostics. `null` when the request did not supply `diagnostics`, or when it did and no prompt-cache divergence was detected.

              - `cache_miss_reason: BetaCacheMissReason or null`

                Explains why the prompt cache could not fully reuse the prefix from the request identified by `diagnostics.previous_message_id`. `null` means diagnosis is still pending — the response was serialized before the background comparison completed.

                - `BetaCacheMissModelChanged object`

                  A `cache_miss_reason` for a request whose `model` or `speed` differs from the previous request's.

                  See the [cache diagnostics guide](https://platform.claude.com/docs/en/build-with-claude/cache-diagnostics?sdk=http#cache-miss-reason-types) to learn what to change for each reason.

                  - `type: "model_changed"`

                    default: model_changed

                  - `cache_missed_input_tokens: number`

                    Approximate number of input tokens that would have been read from cache had the prefix matched the previous request.

                - `BetaCacheMissSystemChanged object`

                  A `cache_miss_reason` for a request whose `system` differs from the previous request's.

                  See the [cache diagnostics guide](https://platform.claude.com/docs/en/build-with-claude/cache-diagnostics?sdk=http#cache-miss-reason-types) to learn what to change for each reason.

                  - `type: "system_changed"`

                    default: system_changed

                  - `cache_missed_input_tokens: number`

                    Approximate number of input tokens that would have been read from cache had the prefix matched the previous request.

                - `BetaCacheMissToolsChanged object`

                  A `cache_miss_reason` for a request whose `tools` differ from the previous request's, for example because tools were added, removed, or reordered.

                  See the [cache diagnostics guide](https://platform.claude.com/docs/en/build-with-claude/cache-diagnostics?sdk=http#cache-miss-reason-types) to learn what to change for each reason.

                  - `type: "tools_changed"`

                    default: tools_changed

                  - `cache_missed_input_tokens: number`

                    Approximate number of input tokens that would have been read from cache had the prefix matched the previous request.

                - `BetaCacheMissMessagesChanged object`

                  A `cache_miss_reason` for a request whose `messages` differ from the previous request's in an earlier entry, instead of only having entries appended. The `model`, `system`, and `tools` match.

                  See the [cache diagnostics guide](https://platform.claude.com/docs/en/build-with-claude/cache-diagnostics?sdk=http#cache-miss-reason-types) to learn what to change for each reason.

                  - `type: "messages_changed"`

                    default: messages_changed

                  - `cache_missed_input_tokens: number`

                    Approximate number of input tokens that would have been read from cache had the prefix matched the previous request.

                - `BetaCacheMissPreviousMessageNotFound object`

                  A `cache_miss_reason` for when the API doesn't have a stored record of the request that `diagnostics.previous_message_id` references.

                  This doesn't mean that this request changed.

                  See the [cache diagnostics guide](https://platform.claude.com/docs/en/build-with-claude/cache-diagnostics?sdk=http#cache-miss-reason-types) to learn what to change for each reason.

                  - `type: "previous_message_not_found"`

                    default: previous_message_not_found

                - `BetaCacheMissUnavailable object`

                  A `cache_miss_reason` for when the API can't give a diagnosis. The request itself was processed normally.

                  This includes a request whose `model`, `system`, and `tools` match the previous request's but whose other prompt-affecting parameters, such as `thinking` or `tool_choice`, differ.

                  See the [cache diagnostics guide](https://platform.claude.com/docs/en/build-with-claude/cache-diagnostics?sdk=http#cache-miss-reason-types) to learn what to change for each reason.

                  - `type: "unavailable"`

                    default: unavailable

            - `model: Model`

              The model that will complete your prompt.

              See [models](https://docs.anthropic.com/en/docs/models-overview) for additional details and options.

            - `role: "assistant"`

              Conversational role of the generated message.

              This will always be `"assistant"`.

              default: assistant

            - `stop_details: BetaStopDetails or null`

              Structured information about why model output stopped.

              This is `null` when the `stop_reason` has no additional detail to report.

              - `BetaRefusalStopDetails object`

                Structured information about a refusal.

                - `type: "refusal"`

                  default: refusal

                - `category: "cyber" or "bio" or "frontier_llm" or 3 more or null`

                  The policy category that triggered the refusal.

                  `null` when the refusal doesn't map to a named category.

                  - `"cyber"`

                    The request could enable cyber harm, such as malware or exploit development. Benign cybersecurity work can also trigger this category.

                  - `"bio"`

                    The request could enable biological harm, such as dangerous lab methods. Beneficial life sciences work can also trigger this category.

                  - `"frontier_llm"`

                    The request may involve work that could speed up frontier AI development. Adjacent AI research work can also trigger this category.

                  - `"reasoning_extraction"`

                    The request asks the model to reproduce its internal reasoning in the response text. To get reasoning in a structured form instead, use [adaptive thinking](https://platform.claude.com/docs/en/build-with-claude/adaptive-thinking?sdk=http).

                  - `"general_harms"`

                    The request could be related to an area that was determined as harmful. Benign work might sometimes trigger this category.

                  - `"cryptanalysis"`

                    The request could help with research aimed at breaking widely used cryptography deployed in real-world systems, including legacy or deprecated schemes, or at solving the math problems that this cryptography relies on. Benign math and cybersecurity work can also trigger this category.

                - `explanation: string or null`

                  Human-readable explanation of the refusal.

                  This text is not guaranteed to be stable. `null` when no explanation is available for the category.

                - `fallback_credit_token: string or null`

                  Opaque code that refunds the cache-miss cost when retrying this refused
                  request on the fallback model. Pass it as `fallback_credit_token` on the
                  retry request. Expires 5 minutes after the refusal.

                  The retry is sent either with the same request body (`system`, `messages`,
                  `tools`, and other render-shaping fields), or with the same body plus one
                  appended `assistant` message whose content is the partial text (with any
                  trailing whitespace stripped from the final text block) and paired
                  server-tool blocks from this refusal — which also authorizes that
                  appended turn as an assistant-prefill continuation on models that otherwise
                  disallow prefill. A token minted mid-server-tool-loop whose partial content
                  was continuable may only be redeemed the second way — if a same-body retry
                  is rejected with a 400 saying the token must be redeemed by continuing the
                  partial response, retry the second way instead. Either way: same workspace,
                  same platform; a mismatch is a 400. Resending a token for an already-warm
                  prefix is permitted but yields no additional credit.

                  `null` when the refused model isn't eligible for a fallback credit.

                - `fallback_has_prefill_claim: boolean or null`

                  Whether the accompanying `fallback_credit_token` may be redeemed with the
                  appended-assistant retry form. Only set when `fallback_credit_token` is
                  present.

                  `true`: retry by resending the same request body plus one appended
                  `assistant` message whose content is this response's `content` with any
                  trailing whitespace stripped from the final text block and unpaired
                  `tool_use` blocks omitted (the same appended-turn shape described on
                  `fallback_credit_token`), with the token attached. `false`: retry by
                  resending the original request body unchanged, with the token attached —
                  the appended-assistant form is not available for this refusal (no
                  continuable partial content, or the request uses `output_format` or a
                  `tool_choice` that forces tool use). One exception: when the request used
                  `output_format` or a forced `tool_choice` and the refusal arrived after
                  server tools (including MCP connector tools) had already executed, the
                  token may not be redeemable by either retry form; if the exact-body retry
                  is then rejected with a 400 saying the token must be redeemed by
                  continuing the partial response, discard the token and retry without it.

                  Advisory: if an appended-assistant retry is rejected with a 400 despite
                  `true`, fall back to resending the original request body with the token.

                - `recommended_model: string or null`

                  The server's suggested retry target for this refusal. Populated when a fallback attempt could not be made (the fallback model's rate limit was exhausted, or it was overloaded); names the fallback model the caller can retry directly. Null otherwise.

                - `resumption: BetaRefusalStopDetailsResumption or null`

                  Whether another model can take over the turn with a token. `null` when the request does not enable `resumption`. When it is set, `fallback_credit_token` and `fallback_has_prefill_claim` are `null`.

                  - `BetaResumptionAvailableOnOtherModel object`

                    This refusal has a token for another model.

                    - `type: "available_on_other_model"`

                      default: available_on_other_model

                    - `token: string`

                      Opaque token that lets another model take over the turn. Send the request again with `model` set to a permitted fallback target of the model that refused, without `fallbacks`, and with `resumption` set to `{"type": "enabled", "token": "..."}`, using this value as the token. To continue the turn, end `messages` in all of the complete blocks of the turn. To start again, send none of them. The token expires 5 minutes after the refusal.

                  - `BetaResumptionUnavailable object`

                    This stop has no token.

                    - `type: "unavailable"`

                      default: unavailable

              - `BetaPauseStopDetails object`

                The server paused the turn. The caller continues it by sending the request again with the response's content at the end of `messages` in an `assistant` message. That request also sends the token, or disables `resumption`.

                - `type: "pause_turn"`

                  default: pause_turn

                - `resumption: BetaStopDetailsResumption`

                  Whether this stop has a token.

                  - `BetaResumptionAvailable object`

                    This stop has a token.

                    - `type: "available"`

                      default: available

                    - `token: string`

                      Opaque token that continues the turn. Send the request again with the response's content at the end of `messages` in an `assistant` message, and `resumption` set to `{"type": "enabled", "token": "..."}`, using this value as the token.

                      Store the token and send it back unchanged, within 24 hours. It can be far larger than the rest of the response, and its size and encoding can change.

                  - `BetaResumptionUnavailable object`

                    This stop has no token.

              - `BetaMaxTokensStopDetails object`

                The response reached `max_tokens`.

                - `type: "max_tokens"`

                  default: max_tokens

                - `resumption: BetaStopDetailsResumption`

                  Whether this stop has a token.

              - `BetaServerTimeoutStopDetails object`

                The response reached the server timeout.

                - `type: "server_timeout"`

                  default: server_timeout

                - `resumption: BetaStopDetailsResumption`

                  Whether this stop has a token.

              - `BetaEndTurnStopDetails object`

                The model reached a natural stopping point.

                - `type: "end_turn"`

                  default: end_turn

              - `BetaToolUseStopDetails object`

                The model called one or more tools.

                - `type: "tool_use"`

                  default: tool_use

              - `BetaStopSequenceStopDetails object`

                The model wrote a stop sequence.

                - `type: "stop_sequence"`

                  default: stop_sequence

              - `BetaCompactionStopDetails object`

                The server compacted the conversation.

                - `type: "compaction"`

                  default: compaction

              - `BetaModelContextWindowExceededStopDetails object`

                The turn filled the model's context window.

                - `type: "model_context_window_exceeded"`

                  default: model_context_window_exceeded

              - `BetaSchemaEnforcementFailedStopDetails object`

                The model's output didn't match your schema.

                - `type: "schema_enforcement_failed"`

                  default: schema_enforcement_failed

            - `stop_reason: BetaStopReason or null`

              The reason the response stopped.

              Possible values:

              * `"end_turn"`: The model reached a natural stopping point.
              * `"max_tokens"`: The response reached your `max_tokens` limit or the model's maximum.
              * `"stop_sequence"`: The model generated one of your `stop_sequences`.
              * `"tool_use"`: The model called one or more tools.
              * `"pause_turn"`: The API paused a long-running turn. To continue, send the response back as-is in another request.
              * `"refusal"`: Streaming classifiers intervened to handle a possible policy violation.
              * `"model_context_window_exceeded"`: The model reached its context window limit.
              * `"schema_enforcement_failed"`: The model's output didn't match the schema of your output format or strict tool. Discard the response, and don't run its tool calls.

              This value is null only in the `message_start` event of a streaming response.

              - `"end_turn"`

              - `"max_tokens"`

              - `"stop_sequence"`

              - `"tool_use"`

              - `"pause_turn"`

              - `"server_timeout"`

              - `"compaction"`

              - `"refusal"`

              - `"model_context_window_exceeded"`

              - `"schema_enforcement_failed"`

            - `stop_sequence: string or null`

              Which custom stop sequence was generated, if any.

              This value will be a non-null string if one of your custom stop sequences was generated.

            - `usage: BetaUsage`

              Billing and rate-limit usage.

              Anthropic's API bills and rate-limits by token counts, as tokens represent the underlying cost to our systems.

              Under the hood, the API transforms requests into a format suitable for the model. The model's output then goes through a parsing stage before becoming an API response. As a result, the token counts in `usage` will not match one-to-one with the exact visible content of an API request or response.

              For example, `output_tokens` will be non-zero, even for an empty string response from Claude.

              Total input tokens in a request is the summation of `input_tokens`, `cache_creation_input_tokens`, and `cache_read_input_tokens`.

              - `cache_creation: BetaCacheCreation or null`

                Breakdown of cached tokens by TTL

                - `ephemeral_1h_input_tokens: number`

                  The number of input tokens used to create the 1 hour cache entry.

                  default: 0, minimum: 0

                - `ephemeral_5m_input_tokens: number`

                  The number of input tokens used to create the 5 minute cache entry.

                  default: 0, minimum: 0

              - `cache_creation_input_tokens: number or null`

                The number of input tokens used to create the cache entry.

                minimum: 0

              - `cache_read_input_tokens: number or null`

                The number of input tokens read from the cache.

                minimum: 0

              - `fallback_credit: BetaFallbackCreditUsage or null`

                Outcome of the `fallback_credit_token` presented on this request.

                Present on every response to a non-batch request that carried a
                `fallback_credit_token`, in either redemption mode; absent otherwise (batch
                items accept and ignore the token and carry no outcome object).

                - `status: BetaFallbackCreditRedeemed or BetaFallbackCreditNotApplied`

                  Whether the fallback-credit reprice was applied to this response's billing.

                  A union discriminated on `type`. `redeemed`: the retry is billed as if
                  the conversation had been on the retry model all along — including when the
                  resulting shift is zero because there was nothing to move. `not_applied`:
                  no reprice was applied; the arm's `reason` says why.

                  - `BetaFallbackCreditRedeemed object`

                    The reprice was applied: the retry is billed as if the conversation
                    had been on the retry model all along.

                    - `type: "redeemed"`

                      default: redeemed

                  - `BetaFallbackCreditNotApplied object`

                    No reprice was applied; `reason` says why.

                    - `type: "not_applied"`

                      default: not_applied

                    - `reason: "body_mismatch" or "continuation_excluded" or "continuation_only" or 9 more`

                      Why the reprice was not applied.

                      A closed enum; additions to the redemption-check vocabulary arrive as
                      deliberate schema updates.

                      - `"body_mismatch"`

                      - `"continuation_excluded"`

                      - `"continuation_only"`

                      - `"expired"`

                      - `"invalid_target_model"`

                      - `"not_enabled"`

                      - `"reprice_unavailable"`

                      - `"temporarily_unavailable"`

                      - `"variant_fields_present"`

                      - `"wrong_organization"`

                      - `"wrong_platform"`

                      - `"wrong_workspace"`

                    - `remove_to_redeem: optional array of string or null`

                      Request fields to remove before retrying, so the retry can redeem this
                      token.

                      Present exactly when `reason` is `variant_fields_present` — never null,
                      never an empty array; absent otherwise. Fields are named only from your own request, and only after
                      the sealed variant hash matched. A served best-effort retry has already
                      been billed at normal price; nothing redeems retroactively, but a corrected
                      re-send inside the token's five-minute window can still redeem.

              - `inference_geo: string or null`

                The geographic region where inference was performed for this request.

              - `input_tokens: number`

                The number of input tokens which were used.

                minimum: 0

              - `iterations: BetaIterationsUsage or null`

                Per-iteration token usage breakdown.

                Each entry represents one sampling iteration, with its own input/output token counts and cache statistics, discriminated by `type`. For `message` entries (model sampling iterations, such as the turns of a server-side tool use loop), this allows you to:

                - Calculate the context window size from the last `message` entry
                - Understand token accumulation across server-side tool use loops

                A `compaction` entry reports the token usage of the compaction operation itself — the server-side request that summarizes the context being closed — NOT the size of the context that was compacted away, and its token counts can be much smaller than that closed context (for example, a compaction that closes a ~200k-token context can report only a few thousand tokens). Do not derive the context window size from a `compaction` entry, even when it is the last entry. A `compaction` entry's tokens are not included in the top-level `usage` fields. When an input-token trigger is in effect (the default — 150,000 tokens unless configured otherwise), each `compaction` entry closes a context that had reached at least that threshold, though the context can exceed it by the final iteration's output and tool results.

                - `BetaMessageIterationUsage object`

                  Token usage for a sampling iteration.

                  - `type: "message"`

                    Usage for a sampling iteration

                    default: message

                  - `cache_creation: BetaCacheCreation or null`

                    Breakdown of cached tokens by TTL

                  - `cache_creation_input_tokens: number`

                    The number of input tokens used to create the cache entry.

                    default: 0, minimum: 0

                  - `cache_read_input_tokens: number`

                    The number of input tokens read from the cache.

                    default: 0, minimum: 0

                  - `input_tokens: number`

                    The number of input tokens which were used.

                    minimum: 0

                  - `model: Model or null`

                    The model that will complete your prompt.

                    See [models](https://docs.anthropic.com/en/docs/models-overview) for additional details and options.

                  - `output_tokens: number`

                    The number of output tokens which were used.

                    minimum: 0

                - `BetaCompactionIterationUsage object`

                  Token usage for a compaction iteration.

                  - `type: "compaction"`

                    Usage for a compaction iteration

                    default: compaction

                  - `cache_creation: BetaCacheCreation or null`

                    Breakdown of cached tokens by TTL

                  - `cache_creation_input_tokens: number`

                    The number of input tokens used to create the cache entry.

                    default: 0, minimum: 0

                  - `cache_read_input_tokens: number`

                    The number of input tokens read from the cache.

                    default: 0, minimum: 0

                  - `input_tokens: number`

                    The number of input tokens which were used.

                    minimum: 0

                  - `output_tokens: number`

                    The number of output tokens which were used.

                    minimum: 0

                - `BetaAdvisorMessageIterationUsage object`

                  Token usage for an advisor sub-inference iteration.

                  - `type: "advisor_message"`

                    Usage for an advisor sub-inference iteration

                    default: advisor_message

                  - `cache_creation: BetaCacheCreation or null`

                    Breakdown of cached tokens by TTL

                  - `cache_creation_input_tokens: number`

                    The number of input tokens used to create the cache entry.

                    default: 0, minimum: 0

                  - `cache_read_input_tokens: number`

                    The number of input tokens read from the cache.

                    default: 0, minimum: 0

                  - `input_tokens: number`

                    The number of input tokens which were used.

                    minimum: 0

                  - `model: Model`

                    The model that will complete your prompt.

                    See [models](https://docs.anthropic.com/en/docs/models-overview) for additional details and options.

                  - `output_tokens: number`

                    The number of output tokens which were used.

                    minimum: 0

                - `BetaFallbackMessageIterationUsage object`

                  Token usage for the fallback-model attempt of a server-side fallback request.

                  The terminal entry of a fallback-served turn: when a fallback hop's
                  output is the returned message, the entry for the iteration that
                  completed it carries this type in place of `message`. A declined hop
                  and the serving hop's earlier tool-loop iterations produce `message`
                  entries. Whether a fallback model served the response is signalled by
                  the presence of this entry in `usage.iterations`.

                  - `type: "fallback_message"`

                    Usage for the fallback-model attempt that served the response

                    default: fallback_message

                  - `cache_creation: BetaCacheCreation or null`

                    Breakdown of cached tokens by TTL

                  - `cache_creation_input_tokens: number`

                    The number of input tokens used to create the cache entry.

                    default: 0, minimum: 0

                  - `cache_read_input_tokens: number`

                    The number of input tokens read from the cache.

                    default: 0, minimum: 0

                  - `input_tokens: number`

                    The number of input tokens which were used.

                    minimum: 0

                  - `model: Model`

                    The model that will complete your prompt.

                    See [models](https://docs.anthropic.com/en/docs/models-overview) for additional details and options.

                  - `output_tokens: number`

                    The number of output tokens which were used.

                    minimum: 0

              - `output_tokens: number`

                The number of output tokens which were used.

                minimum: 0

              - `output_tokens_details: BetaOutputTokensDetails or null`

                Breakdown of output tokens by category.

                `output_tokens` remains the inclusive, authoritative total used for billing.
                This object provides a read-only decomposition for observability — for example,
                how many of the billed output tokens were spent on internal reasoning that may
                have been summarized before being returned to you.

                - `thinking_tokens: number`

                  Number of output tokens the model generated as internal reasoning, including
                  the thinking-block delimiter tokens.

                  Reflects the raw reasoning the model produced, not the (possibly shorter)
                  summarized thinking text returned in the response body. It may differ from the model's exact
                  generation count by a small number of tokens. Always ≤ `output_tokens`;
                  `output_tokens - thinking_tokens` approximates the non-reasoning output.

                  default: 0, minimum: 0

              - `server_tool_use: BetaServerToolUsage or null`

                The number of server tool requests.

                - `web_fetch_requests: number`

                  The number of web fetch tool requests.

                  default: 0, minimum: 0

                - `web_search_requests: number`

                  The number of web search tool requests.

                  default: 0, minimum: 0

              - `service_tier: "standard" or "priority" or "batch" or null`

                If the request used the priority, standard, or batch tier.

                - `"standard"`

                - `"priority"`

                - `"batch"`

              - `speed: "standard" or "fast" or null`

                The inference speed mode used for this request.

                - `"standard"`

                - `"fast"`

            - `incomplete_content: optional array of BetaIncompleteContentBlock`

              The block that was left out of `content` because the response stopped before the block finished. `[]` when no block was left out or the block is not shown, and in `message_start`: a streaming client builds the list from the block that closes with `incomplete: true`. Do not send an item back in a request.

              - `BetaIncompleteTextBlock object`

                - `type: "incomplete_text"`

                  default: incomplete_text

                - `citations: array of BetaTextCitation or null`

                  - `BetaCitationCharLocation object`

                  - `BetaCitationPageLocation object`

                  - `BetaCitationContentBlockLocation object`

                  - `BetaCitationsWebSearchResultLocation object`

                  - `BetaCitationSearchResultLocation object`

                - `text: string`

              - `BetaIncompleteThinkingBlock object`

                - `type: "incomplete_thinking"`

                  default: incomplete_thinking

                - `thinking: string`

              - `BetaIncompleteToolUseBlock object`

                - `type: "incomplete_tool_use"`

                  default: incomplete_tool_use

                - `name: string`

                - `partial_json: string`

                  The input so far. It can be empty, and it can be invalid JSON.

                - `tool_use_id: string`

                - `toolset_name: string or null`

                - `caller: optional BetaToolUseCaller`

                  Which party invoked the tool call: the model directly, or a server tool on its behalf.

                  - `BetaDirectCaller object`

                    Tool invocation directly from the model.

                  - `BetaServerToolCaller object`

                    Tool invocation generated by a server-side tool.

                  - `BetaServerToolCaller20260120 object`

              - `BetaIncompleteServerToolUseBlock object`

                - `type: "incomplete_server_tool_use"`

                  default: incomplete_server_tool_use

                - `name: string`

                - `partial_json: string`

                  The input so far. It can be empty, and it can be invalid JSON.

                - `tool_use_id: string`

                - `caller: optional BetaToolUseCaller`

                  Which party invoked the tool call: the model directly, or a server tool on its behalf.

              - `BetaIncompleteMCPToolUseBlock object`

                - `type: "incomplete_mcp_tool_use"`

                  default: incomplete_mcp_tool_use

                - `name: string`

                - `partial_json: string`

                  The input so far. It can be empty, and it can be invalid JSON.

                - `server_name: string`

                - `tool_use_id: string`

            - `input_transformations: optional array of BetaInputTransformation or null`

              Changes the API made to the request's input before showing it to the model,
              and blocks that failed a binding check but were left unchanged: one entry per
              block, in request order. Two entry types today. `thinking_dropped` — a
              `thinking`, `redacted_thinking` or `connector_text` block from the request's
              `messages` that was removed from the prompt instead of being shown to the
              model because it failed a binding check. `thinking_mismatch_allowed` — a
              `thinking` or `redacted_thinking` block that failed the conversation check
              (the conversation before it differs from the one it was created in, or it
              carries no record of one on a model that requires it) and was shown to the
              model all the same, because that check is not enforced for this request.
              More entry types may be added over time; ignore types you do not recognize.

              Requires `anthropic-beta: thinking-binding-controls-2026-08-01`. With this
              header, models that support extended thinking always return this array, even
              if it's empty (`[]`). Without the header, the API can still remove blocks but
              won't report them. Removed blocks don't count toward `usage.input_tokens`;
              blocks left in place do. When streaming, the array arrives in `message_start`.
              If a `message_delta` event sends the array again, use the last copy. After a
              mid-stream server-side model fallback, that copy lists the entries for the
              model that served the response.

              - `BetaThinkingDroppedInputTransformation object`

                - `type: "thinking_dropped"`

                  Always `thinking_dropped` for this entry type.

                  default: thinking_dropped

                - `path: string`

                  Where the removed block was in your request, as `messages.{i}.content.{j}`:
                  `i` indexes the `messages` array you sent and `j` that message's `content`
                  array — the same form error messages use.

                - `reason: "model_binding_mismatch" or "prefix_binding_mismatch" or "organization_binding_mismatch" or "end_user_binding_mismatch"`

                  Which binding check removed the block: `model_binding_mismatch` — it was
                  created by a model whose reasoning the requested model may not read;
                  `prefix_binding_mismatch` — the conversation before it differs from the
                  conversation it was created in (the rest of that turn's consecutive thinking
                  blocks are removed with it, each with this reason);
                  `organization_binding_mismatch` — it was created under a different
                  organization (an Anthropic organization, AWS account or Google Cloud project)
                  and this organization is not one of its additional organizations;
                  `end_user_binding_mismatch` — it was created for a different end user, or
                  was removed by the consumer-organization binding. A block that would fail
                  several checks reports one reason, in this order of precedence:
                  `organization_binding_mismatch`, `end_user_binding_mismatch`,
                  `model_binding_mismatch`, `prefix_binding_mismatch`.

                  - `"model_binding_mismatch"`

                  - `"prefix_binding_mismatch"`

                  - `"organization_binding_mismatch"`

                  - `"end_user_binding_mismatch"`

              - `BetaThinkingMismatchAllowedInputTransformation object`

                - `type: "thinking_mismatch_allowed"`

                  Always `thinking_mismatch_allowed` for this entry type.

                  default: thinking_mismatch_allowed

                - `path: string`

                  Where the block is in your request, as `messages.{i}.content.{j}`:
                  `i` indexes the `messages` array you sent and `j` that message's `content`
                  array — the same form error messages use.

                - `reason: "model_binding_mismatch" or "prefix_binding_mismatch" or "organization_binding_mismatch" or "end_user_binding_mismatch"`

                  Which binding check the block failed; the block was shown to the model all
                  the same. Always `prefix_binding_mismatch` today — the conversation before
                  the block differs from the conversation it was created in, or the block
                  carries no record of one on a model that requires it. Were the check
                  enforced for this request, the block would have been removed or the request
                  rejected (`thinking.block_binding.prefix_mismatch_behavior`). A removal also
                  takes the rest of that turn's consecutive thinking blocks, whereas here each
                  block is checked on its own, so `thinking_mismatch_allowed` entries are a
                  lower bound on what enforcement would remove.

                  - `"model_binding_mismatch"`

                  - `"prefix_binding_mismatch"`

                  - `"organization_binding_mismatch"`

                  - `"end_user_binding_mismatch"`

      - `content_unavailable_reason: BetaComplianceReviewContentUnavailableReason or null`

        Why `content` is null. Null when `content` is set. New types can appear, so accept a type that you don't know.

        - `BetaComplianceReviewContentNotCaptured object`

          No copy of the message was stored.

          - `type: "not_captured"`

        - `BetaComplianceReviewStoredCopyUnavailable object`

          A copy of the message was stored and can't be returned.

          - `type: "stored_copy_unavailable"`

      - `message_id: string`

        The ID of the message, such as `msg_...`.

      - `model: string or null`

        The model that the call named. Null when none was recorded.

  - `item_id: string`

    The ID of the item. For a message, its own ID, such as `msg_...`.

  - `organization_id: string`

    The UUID of the organization that the item belongs to. For a message, the organization that sent it.

  - `read_reason: BetaComplianceReviewReadReason`

    Why the item is readable. New types can appear, so accept a type that you don't know.

    - `BetaComplianceReviewSafeguardsReason object`

      Anthropic flagged the item for your organization to review.

      - `type: "safeguards_review"`

  - `user_profile_id: string or null`

    The ID of the user profile that the item was attributed to (`uprof_...`). Null when none was recorded.

  - `workspace_id: string or null`

    The ID of the workspace (`wrkspc_...`). Null when the item isn't attributed to a workspace.

#### Example

```bash
curl https://api.anthropic.com/v1/compliance/review/items/$ITEM_ID \
    -H 'anthropic-version: 2026-10-21' \
    -H "Authorization: Bearer $ANTHROPIC_API_KEY"
```

##### Response (200)

```json
{
  "actor": {
    "email_address": "email_address",
    "type": "user_actor",
    "user_id": "user_id"
  },
  "content_expires_at": "2019-12-27T18:11:19.117Z",
  "created_at": "2019-12-27T18:11:19.117Z",
  "details": {
    "content": {
      "request": {
        "foo": "bar"
      },
      "response": {
        "id": "msg_013Zva2CMHLNnXjNJJKqJ2EF",
        "container": {
          "id": "container_011CpZohnwH4vuy7gazohgSP",
          "expires_at": "2019-12-27T18:11:19.117Z",
          "skills": [
            {
              "skill_id": "pdf",
              "type": "anthropic",
              "version": "latest"
            }
          ]
        },
        "content": [
          {
            "citations": null,
            "text": "Hi! My name is Claude.",
            "type": "text"
          }
        ],
        "context_management": {
          "applied_edits": [
            {
              "cleared_input_tokens": 0,
              "cleared_tool_uses": 0,
              "type": "clear_tool_uses_20250919"
            }
          ]
        },
        "diagnostics": null,
        "model": "claude-opus-5-5",
        "role": "assistant",
        "stop_details": null,
        "stop_reason": "end_turn",
        "stop_sequence": null,
        "type": "message",
        "usage": {
          "cache_creation": {
            "ephemeral_1h_input_tokens": 0,
            "ephemeral_5m_input_tokens": 0
          },
          "cache_creation_input_tokens": 2051,
          "cache_read_input_tokens": 2051,
          "fallback_credit": {
            "status": {
              "type": "redeemed"
            }
          },
          "inference_geo": "global",
          "input_tokens": 2095,
          "iterations": [
            {
              "cache_creation": {
                "ephemeral_1h_input_tokens": 0,
                "ephemeral_5m_input_tokens": 0
              },
              "cache_creation_input_tokens": 0,
              "cache_read_input_tokens": 0,
              "input_tokens": 0,
              "model": "claude-opus-5-6",
              "output_tokens": 0,
              "type": "message"
            }
          ],
          "output_tokens": 503,
          "output_tokens_details": {
            "thinking_tokens": 0
          },
          "server_tool_use": {
            "web_fetch_requests": 2,
            "web_search_requests": 0
          },
          "service_tier": "standard",
          "speed": "standard"
        },
        "incomplete_content": [
          {
            "citations": [
              {
                "cited_text": "The grass is green. The sky is blue.",
                "document_index": 0,
                "document_title": "My Document",
                "end_char_index": 36,
                "file_id": "file_011CNha8iCJcU1wXNR6q4V8w",
                "start_char_index": 0,
                "type": "char_location"
              }
            ],
            "text": "text",
            "type": "incomplete_text"
          }
        ],
        "input_transformations": []
      },
      "type": "create_message"
    },
    "content_unavailable_reason": {
      "type": "not_captured"
    },
    "message_id": "message_id",
    "model": "model",
    "type": "message"
  },
  "item_id": "item_id",
  "organization_id": "organization_id",
  "read_reason": {
    "type": "safeguards_review"
  },
  "type": "compliance_review_item",
  "user_profile_id": "user_profile_id",
  "workspace_id": "workspace_id"
}
```

#### Example (Claude Platform on AWS)

```bash
curl https://aws-external-anthropic.$AWS_REGION.api.aws/v1/compliance/review/items/$ITEM_ID \
    -H 'anthropic-version: 2026-10-21' \
    --aws-sigv4 "aws:amz:$AWS_REGION:aws-external-anthropic" \
    --user "$AWS_ACCESS_KEY_ID:$AWS_SECRET_ACCESS_KEY" \
    -H "x-amz-security-token: $AWS_SESSION_TOKEN" \
    -H "anthropic-workspace-id: $ANTHROPIC_AWS_WORKSPACE_ID"
```

#### Example (Google Cloud, Anthropic managed)

```bash
curl https://claude.googleapis.com/v1/projects/$ANTHROPIC_GOOGLE_CLOUD_PROJECT/locations/global/claudeOrganization/invoke/v1/compliance/review/items/$ITEM_ID \
    -H 'anthropic-version: 2026-10-21' \
    -H "Authorization: Bearer $(gcloud auth application-default print-access-token)"
```