---
title: Compliance Settings
url: https://platform.claude.com/docs/en/api/beta/organization/compliance_settings
---

# Compliance Settings

## Get Compliance Settings

**GET** `/v1/organizations/compliance_settings`

Retrieve your organization's Compliance Settings.

Compliance Settings is a singleton resource: there is exactly one per
organization, addressed without an identifier. The `state` field reflects
whether the Compliance API is enabled. An organization with a parent
organization reads the state inherited from the parent's configuration, or
`enabled` if the Compliance API is on for that organization by itself.

### Headers

- `"anthropic-version": optional string`

  The version of the Claude API you want to use.

  Read more about versioning and our version history [here](https://platform.claude.com/docs/en/api/versioning?sdk=http).

- `"anthropic-beta": optional array of AnthropicBeta`

  Optional. Send `efs-2026-10-01` in this header to use this endpoint's beta features: additional parameters, accepted values and response fields.

  - `string`

  - `"computer-use-2024-10-22"`

  - `"computer-use-2025-01-24"`

  - `"output-128k-2025-02-19"`

  - `"mcp-client-2025-04-04"`

  - `"mcp-client-2025-11-20"`

  - `"dev-full-thinking-2025-05-14"`

  - `"interleaved-thinking-2025-05-14"`

  - `"code-execution-2025-05-22"`

  - `"context-1m-2025-08-07"`

  - `"context-management-2025-06-27"`

  - `"model-context-window-exceeded-2025-08-26"`

  - `"fast-mode-2026-02-01"`

  - `"output-300k-2026-03-24"`

  - `"user-profiles-2026-03-24"`

  - `"user-profiles-2026-08-18"`

  - `"user-profiles-2026-09-04"`

  - `"advisor-tool-2026-03-01"`

  - `"managed-agents-2026-04-01"`

  - `"dreaming-2026-04-21"`

  - `"thinking-token-count-2026-05-13"`

  - `"server-side-fallback-2026-06-01"`

  - `"server-side-fallback-2026-07-01"`

  - `"fallback-credit-2026-06-01"`

  - `"fallback-credit-2026-07-01"`

  - `"agent-memory-2026-07-22"`

  - `"mid-conversation-tool-changes-2026-07-01"`

  - `"compact-2026-01-12"`

  - `"computer-use-2025-11-24"`

  - `"mcp-tunnels-2026-06-22"`

  - `"structured-outputs-2025-11-13"`

  - `"task-budgets-2026-03-13"`

  - `"thinking-display-updates-2026-08-18"`

  - `"mid-conversation-output-config-2026-07-01"`

  - `"thinking-binding-controls-2026-08-01"`

  - `"mid-conversation-system-clear-at-2026-08-21"`

  - `"compact-2026-09-04"`

  - `"inline-tools-2026-09-15"`

  - `"mcp-client-2026-09-15"`

  - `"ce-plugins-2026-09-01"`

  - `"spend-limit-reads-2026-09-26"`

  - `"telemetry-destinations-2026-08-11"`

  - `"webhooks-2026-10-07"`

  - `"admin-user-sign-out-2026-10-08"`

  - `"message-threads-2026-08-12"`

  - `"analytics-usage-cost-2026-08-24"`

  - `"experimental-claude-tag-2026-10-21"`

  - `"admin-ip-allowlist-2026-10-22"`

  - `"ce-claude-code-managed-settings-2026-10-06"`

  - `"ce-connectors-2026-09-16"`

  - `"ce-project-tags-2026-10-09"`

  - `"efs-2026-10-01"`

  - `"google-managed-data-controls-2026-09-01"`

  - `"mcp-client-2026-11-21"`

  - `"platform-efs-attestation-2026-11-05"`

  - `"resumption-2026-10-08"`

  - `"thinking-display-titles-2026-12-01"`

  - `"user-profiles-billing-2026-10-01"`

### Returns

- `BetaComplianceSettings object`

  - `type: "compliance_settings"`

    default: compliance_settings

  - `state: BetaComplianceSettingsState`

    Whether the Compliance API is enabled for this organization.

    - `BetaComplianceSettingsStateEnabled object`

      - `type: "enabled"`

        default: enabled

    - `BetaComplianceSettingsStateDisabled object`

      - `type: "disabled"`

        default: disabled

  - `access_transparency: optional BetaAccessTransparency`

    Read-only. Whether Access Transparency is on for the organization. Returned only when the request sends the `anthropic-beta: efs-2026-10-01` header and Access Transparency is available to the organization; otherwise omitted. If the status can't be read, getting Compliance Settings returns an error; an update still saves, but then reports `disabled` whatever the real status, so get the settings again to check it.

    - `type: "disabled" or "enabled"`

      - `"disabled"`

      - `"enabled"`

### Example

```bash
curl https://api.anthropic.com/v1/organizations/compliance_settings \
    -H 'anthropic-version: 2026-10-21' \
    -H "Authorization: Bearer $ANTHROPIC_API_KEY"
```

#### Response (200)

```json
{
  "state": {
    "type": "enabled"
  },
  "type": "compliance_settings",
  "access_transparency": {
    "type": "disabled"
  }
}
```

### Example (Claude Platform on AWS)

```bash
curl https://aws-external-anthropic.$AWS_REGION.api.aws/v1/organizations/compliance_settings \
    -H 'anthropic-version: 2026-10-21' \
    --aws-sigv4 "aws:amz:$AWS_REGION:aws-external-anthropic" \
    --user "$AWS_ACCESS_KEY_ID:$AWS_SECRET_ACCESS_KEY" \
    -H "x-amz-security-token: $AWS_SESSION_TOKEN" \
    -H "anthropic-workspace-id: $ANTHROPIC_AWS_WORKSPACE_ID"
```

## Update Compliance Settings

**POST** `/v1/organizations/compliance_settings`

Update your organization's Compliance Settings.

Setting `state` to `enabled` turns on the Compliance API and begins
capturing organization activity events. Setting it to `disabled` turns
both off. Access Transparency events are an exception: they are still
captured while the Compliance API is disabled, and the Compliance API
activity feed returns them once it is enabled again. `state` reflects
whether the Compliance API is enabled.

A request that sets `state` to its current value succeeds and leaves the
resource unchanged. Automated provisioning never disables compliance
settings.

A `disabled` request that would turn the Compliance API off can be refused
with a 400 error (`error_code` `compliance_api_in_use`) if the organization
has a feature that requires it. The error message says which feature.

### Headers

- `"anthropic-version": optional string`

  The version of the Claude API you want to use.

  Read more about versioning and our version history [here](https://platform.claude.com/docs/en/api/versioning?sdk=http).

- `"anthropic-beta": optional array of AnthropicBeta`

  Optional. Send `efs-2026-10-01` in this header to use this endpoint's beta features: additional parameters, accepted values and response fields.

  - `string`

  - `"computer-use-2024-10-22"`

  - `"computer-use-2025-01-24"`

  - `"output-128k-2025-02-19"`

  - `"mcp-client-2025-04-04"`

  - `"mcp-client-2025-11-20"`

  - `"dev-full-thinking-2025-05-14"`

  - `"interleaved-thinking-2025-05-14"`

  - `"code-execution-2025-05-22"`

  - `"context-1m-2025-08-07"`

  - `"context-management-2025-06-27"`

  - `"model-context-window-exceeded-2025-08-26"`

  - `"fast-mode-2026-02-01"`

  - `"output-300k-2026-03-24"`

  - `"user-profiles-2026-03-24"`

  - `"user-profiles-2026-08-18"`

  - `"user-profiles-2026-09-04"`

  - `"advisor-tool-2026-03-01"`

  - `"managed-agents-2026-04-01"`

  - `"dreaming-2026-04-21"`

  - `"thinking-token-count-2026-05-13"`

  - `"server-side-fallback-2026-06-01"`

  - `"server-side-fallback-2026-07-01"`

  - `"fallback-credit-2026-06-01"`

  - `"fallback-credit-2026-07-01"`

  - `"agent-memory-2026-07-22"`

  - `"mid-conversation-tool-changes-2026-07-01"`

  - `"compact-2026-01-12"`

  - `"computer-use-2025-11-24"`

  - `"mcp-tunnels-2026-06-22"`

  - `"structured-outputs-2025-11-13"`

  - `"task-budgets-2026-03-13"`

  - `"thinking-display-updates-2026-08-18"`

  - `"mid-conversation-output-config-2026-07-01"`

  - `"thinking-binding-controls-2026-08-01"`

  - `"mid-conversation-system-clear-at-2026-08-21"`

  - `"compact-2026-09-04"`

  - `"inline-tools-2026-09-15"`

  - `"mcp-client-2026-09-15"`

  - `"ce-plugins-2026-09-01"`

  - `"spend-limit-reads-2026-09-26"`

  - `"telemetry-destinations-2026-08-11"`

  - `"webhooks-2026-10-07"`

  - `"admin-user-sign-out-2026-10-08"`

  - `"message-threads-2026-08-12"`

  - `"analytics-usage-cost-2026-08-24"`

  - `"experimental-claude-tag-2026-10-21"`

  - `"admin-ip-allowlist-2026-10-22"`

  - `"ce-claude-code-managed-settings-2026-10-06"`

  - `"ce-connectors-2026-09-16"`

  - `"ce-project-tags-2026-10-09"`

  - `"efs-2026-10-01"`

  - `"google-managed-data-controls-2026-09-01"`

  - `"mcp-client-2026-11-21"`

  - `"platform-efs-attestation-2026-11-05"`

  - `"resumption-2026-10-08"`

  - `"thinking-display-titles-2026-12-01"`

  - `"user-profiles-billing-2026-10-01"`

### Body parameters

- `state: BetaComplianceSettingsStateParam`

  Desired state. Accepts the string shorthand "enabled" or "disabled" in place of the object form; the response always returns the canonical object form.

  - `BetaComplianceSettingsStateEnabledParam object`

    - `type: "enabled"`

  - `BetaComplianceSettingsStateDisabledParam object`

    - `type: "disabled"`

### Returns

- `BetaComplianceSettings object`

  - `type: "compliance_settings"`

    default: compliance_settings

  - `state: BetaComplianceSettingsState`

    Whether the Compliance API is enabled for this organization.

    - `BetaComplianceSettingsStateEnabled object`

      - `type: "enabled"`

        default: enabled

    - `BetaComplianceSettingsStateDisabled object`

      - `type: "disabled"`

        default: disabled

  - `access_transparency: optional BetaAccessTransparency`

    Read-only. Whether Access Transparency is on for the organization. Returned only when the request sends the `anthropic-beta: efs-2026-10-01` header and Access Transparency is available to the organization; otherwise omitted. If the status can't be read, getting Compliance Settings returns an error; an update still saves, but then reports `disabled` whatever the real status, so get the settings again to check it.

    - `type: "disabled" or "enabled"`

      - `"disabled"`

      - `"enabled"`

### Errors

Any method can also return the general [HTTP errors](https://platform.claude.com/docs/en/api/errors?sdk=http).

Each code below is the value of `error.details.error_code` in the response body.

- `compliance_api_in_use` (HTTP status 400)

  The Compliance API can't be disabled because the organization has a feature that requires it. The error message says which feature. For help, contact Anthropic support.

- `sandbox_egress_restricted` (HTTP status 403)

  The request came from a Claude sandbox with restricted network access, which is not allowed to make this request. Send it from outside the sandbox, or from a sandbox with unrestricted network access.

### Example

```bash
curl https://api.anthropic.com/v1/organizations/compliance_settings \
    -H 'Content-Type: application/json' \
    -H 'anthropic-version: 2026-10-21' \
    -H "Authorization: Bearer $ANTHROPIC_API_KEY" \
    -d '{
          "state": {
            "type": "enabled"
          }
        }'
```

#### Response (200)

```json
{
  "state": {
    "type": "enabled"
  },
  "type": "compliance_settings",
  "access_transparency": {
    "type": "disabled"
  }
}
```

### Example (Claude Platform on AWS)

```bash
curl https://aws-external-anthropic.$AWS_REGION.api.aws/v1/organizations/compliance_settings \
    -H 'Content-Type: application/json' \
    -H 'anthropic-version: 2026-10-21' \
    --aws-sigv4 "aws:amz:$AWS_REGION:aws-external-anthropic" \
    --user "$AWS_ACCESS_KEY_ID:$AWS_SECRET_ACCESS_KEY" \
    -H "x-amz-security-token: $AWS_SESSION_TOKEN" \
    -H "anthropic-workspace-id: $ANTHROPIC_AWS_WORKSPACE_ID" \
    -d '{
          "state": {
            "type": "enabled"
          }
        }'
```

## Domain types

### Beta Access Transparency

- `BetaAccessTransparency object`

  Whether Access Transparency is on. Read-only.

  - `type: "disabled" or "enabled"`

    - `"disabled"`

    - `"enabled"`

### Beta Compliance Settings

- `BetaComplianceSettings object`

  - `type: "compliance_settings"`

    default: compliance_settings

  - `state: BetaComplianceSettingsState`

    Whether the Compliance API is enabled for this organization.

    - `BetaComplianceSettingsStateEnabled object`

      - `type: "enabled"`

        default: enabled

    - `BetaComplianceSettingsStateDisabled object`

      - `type: "disabled"`

        default: disabled

  - `access_transparency: optional BetaAccessTransparency`

    Read-only. Whether Access Transparency is on for the organization. Returned only when the request sends the `anthropic-beta: efs-2026-10-01` header and Access Transparency is available to the organization; otherwise omitted. If the status can't be read, getting Compliance Settings returns an error; an update still saves, but then reports `disabled` whatever the real status, so get the settings again to check it.

    - `type: "disabled" or "enabled"`

      - `"disabled"`

      - `"enabled"`

### Beta Compliance Settings State

- `BetaComplianceSettingsState = BetaComplianceSettingsStateEnabled or BetaComplianceSettingsStateDisabled`

  - `BetaComplianceSettingsStateEnabled object`

    - `type: "enabled"`

      default: enabled

  - `BetaComplianceSettingsStateDisabled object`

    - `type: "disabled"`

      default: disabled

### Beta Compliance Settings State Disabled

- `BetaComplianceSettingsStateDisabled object`

  - `type: "disabled"`

    default: disabled

### Beta Compliance Settings State Disabled Param

- `BetaComplianceSettingsStateDisabledParam object`

  - `type: "disabled"`

### Beta Compliance Settings State Enabled

- `BetaComplianceSettingsStateEnabled object`

  - `type: "enabled"`

    default: enabled

### Beta Compliance Settings State Enabled Param

- `BetaComplianceSettingsStateEnabledParam object`

  - `type: "enabled"`

### Beta Compliance Settings State Param

- `BetaComplianceSettingsStateParam = BetaComplianceSettingsStateEnabledParam or BetaComplianceSettingsStateDisabledParam`

  - `BetaComplianceSettingsStateEnabledParam object`

    - `type: "enabled"`

  - `BetaComplianceSettingsStateDisabledParam object`

    - `type: "disabled"`