---
title: Configuration
url: https://platform.claude.com/docs/en/api/beta/organization/claude_code/managed_settings/configuration
---

# Configuration

## Get Claude Code Managed Settings Configuration

**GET** `/v1/organizations/claude_code/managed_settings/configuration`

Retrieve the organization's Claude Code managed settings mode and RBAC Group order.

**Accepted credentials:** an organization-level Admin API key with the `read:claude_code_managed_settings` scope.

Every request must include the beta header `anthropic-beta: ce-claude-code-managed-settings-2026-10-06`. A request without it, or from an organization not enabled for this beta, returns `404`. The Claude Code Managed Settings API is in beta and is available to Claude Enterprise organizations only.

### Headers

- `"anthropic-version": optional string`

  The version of the Claude API you want to use.

  Read more about versioning and our version history [here](https://platform.claude.com/docs/en/api/versioning?sdk=http).

- `"anthropic-beta": array of AnthropicBeta`

  This endpoint is in beta: requests must send `ce-claude-code-managed-settings-2026-10-06` in this header.

  - `string`

  - `"computer-use-2024-10-22"`

  - `"computer-use-2025-01-24"`

  - `"output-128k-2025-02-19"`

  - `"mcp-client-2025-04-04"`

  - `"mcp-client-2025-11-20"`

  - `"dev-full-thinking-2025-05-14"`

  - `"interleaved-thinking-2025-05-14"`

  - `"code-execution-2025-05-22"`

  - `"context-1m-2025-08-07"`

  - `"context-management-2025-06-27"`

  - `"model-context-window-exceeded-2025-08-26"`

  - `"fast-mode-2026-02-01"`

  - `"output-300k-2026-03-24"`

  - `"user-profiles-2026-03-24"`

  - `"user-profiles-2026-08-18"`

  - `"user-profiles-2026-09-04"`

  - `"advisor-tool-2026-03-01"`

  - `"managed-agents-2026-04-01"`

  - `"dreaming-2026-04-21"`

  - `"thinking-token-count-2026-05-13"`

  - `"server-side-fallback-2026-06-01"`

  - `"server-side-fallback-2026-07-01"`

  - `"fallback-credit-2026-06-01"`

  - `"fallback-credit-2026-07-01"`

  - `"agent-memory-2026-07-22"`

  - `"mid-conversation-tool-changes-2026-07-01"`

  - `"compact-2026-01-12"`

  - `"computer-use-2025-11-24"`

  - `"mcp-tunnels-2026-06-22"`

  - `"structured-outputs-2025-11-13"`

  - `"task-budgets-2026-03-13"`

  - `"thinking-display-updates-2026-08-18"`

  - `"mid-conversation-output-config-2026-07-01"`

  - `"thinking-binding-controls-2026-08-01"`

  - `"mid-conversation-system-clear-at-2026-08-21"`

  - `"compact-2026-09-04"`

  - `"inline-tools-2026-09-15"`

  - `"mcp-client-2026-09-15"`

  - `"ce-plugins-2026-09-01"`

  - `"spend-limit-reads-2026-09-26"`

  - `"telemetry-destinations-2026-08-11"`

  - `"webhooks-2026-10-07"`

  - `"admin-user-sign-out-2026-10-08"`

  - `"message-threads-2026-08-12"`

  - `"analytics-usage-cost-2026-08-24"`

  - `"experimental-claude-tag-2026-10-21"`

  - `"admin-ip-allowlist-2026-10-22"`

  - `"ce-claude-code-managed-settings-2026-10-06"`

  - `"ce-connectors-2026-09-16"`

  - `"ce-project-tags-2026-10-09"`

  - `"efs-2026-10-01"`

  - `"google-managed-data-controls-2026-09-01"`

  - `"mcp-client-2026-11-21"`

  - `"platform-efs-attestation-2026-11-05"`

  - `"resumption-2026-10-08"`

  - `"thinking-display-titles-2026-12-01"`

  - `"user-profiles-billing-2026-10-01"`

### Returns

- `BetaClaudeCodeManagedSettingsConfiguration object`

  - `type: "claude_code_managed_settings_configuration"`

    Always `claude_code_managed_settings_configuration`.

    default: claude_code_managed_settings_configuration

  - `mode: BetaClaudeCodeManagedSettingsMode`

    How the organization serves managed settings. In `organization` mode every member receives the organization settings, which are set in claude.ai. In `rbac_groups` mode each member receives the settings of the first RBAC Group in `rbac_group_order` that they belong to. A member in none of them receives the default settings, or no settings if no default is set.

    - `BetaClaudeCodeManagedSettingsOrganizationMode object`

      - `type: "organization"`

        Always `organization`.

        default: organization

    - `BetaClaudeCodeManagedSettingsRBACGroupsMode object`

      - `type: "rbac_groups"`

        Always `rbac_groups`.

        default: rbac_groups

  - `mode_updated_at: string or null`

    When the mode last changed, in RFC 3339 format, or `null` if it never has.

    format: date-time

  - `rbac_group_order: array of string`

    The ID of every RBAC Group with settings, deleted groups included, highest precedence first.

  - `rbac_group_order_version: string`

    An opaque version of `rbac_group_order`, which changes whenever the order does. Send it back with a new order.

### Example

```bash
curl https://api.anthropic.com/v1/organizations/claude_code/managed_settings/configuration \
    -H 'anthropic-version: 2026-10-21' \
    -H 'anthropic-beta: ce-claude-code-managed-settings-2026-10-06' \
    -H "Authorization: Bearer $ANTHROPIC_API_KEY"
```

#### Response (200)

```json
{
  "mode": {
    "type": "organization"
  },
  "mode_updated_at": "2019-12-27T18:11:19.117Z",
  "rbac_group_order": [
    "rbac_group_012rppKaSVsmTo6NqRDXQXNF"
  ],
  "rbac_group_order_version": "rbac_group_order_version",
  "type": "claude_code_managed_settings_configuration"
}
```

## Update Claude Code Managed Settings Configuration

**POST** `/v1/organizations/claude_code/managed_settings/configuration`

Change the organization's Claude Code managed settings mode, the RBAC Group order, or both, in one atomic write.

To change the order, send `rbac_group_order` with the `rbac_group_order_version` from the read the change is based on. If the order has changed since that read, the request returns `409`: read it again and retry. To switch modes only if the order has not changed, send the current `rbac_group_order` and `rbac_group_order_version` with the new `mode`.

A switch to `rbac_groups` mode with no RBAC Group settings and no default settings copies the organization settings into a new default, in the same write, so members keep the settings they had. The copy does not follow later changes to the organization settings. If the organization settings cannot be copied, the request returns `400` and changes nothing. If they cannot be read, are over 1 MiB or are not valid, setting the default settings first avoids the copy.

After a switch to `rbac_groups` mode, a member in no listed RBAC Group receives the default settings, or no settings if no default is set, not the organization settings.

**Accepted credentials:** an organization-level Admin API key with the `write:claude_code_managed_settings` scope.

Every request must include the beta header `anthropic-beta: ce-claude-code-managed-settings-2026-10-06`. A request without it, or from an organization not enabled for this beta, returns `404`. The Claude Code Managed Settings API is in beta and is available to Claude Enterprise organizations only.

A write that returns `503` may have applied. Retrying it is safe.

### Headers

- `"anthropic-version": optional string`

  The version of the Claude API you want to use.

  Read more about versioning and our version history [here](https://platform.claude.com/docs/en/api/versioning?sdk=http).

- `"anthropic-beta": array of AnthropicBeta`

  This endpoint is in beta: requests must send `ce-claude-code-managed-settings-2026-10-06` in this header.

  - `string`

  - `"computer-use-2024-10-22"`

  - `"computer-use-2025-01-24"`

  - `"output-128k-2025-02-19"`

  - `"mcp-client-2025-04-04"`

  - `"mcp-client-2025-11-20"`

  - `"dev-full-thinking-2025-05-14"`

  - `"interleaved-thinking-2025-05-14"`

  - `"code-execution-2025-05-22"`

  - `"context-1m-2025-08-07"`

  - `"context-management-2025-06-27"`

  - `"model-context-window-exceeded-2025-08-26"`

  - `"fast-mode-2026-02-01"`

  - `"output-300k-2026-03-24"`

  - `"user-profiles-2026-03-24"`

  - `"user-profiles-2026-08-18"`

  - `"user-profiles-2026-09-04"`

  - `"advisor-tool-2026-03-01"`

  - `"managed-agents-2026-04-01"`

  - `"dreaming-2026-04-21"`

  - `"thinking-token-count-2026-05-13"`

  - `"server-side-fallback-2026-06-01"`

  - `"server-side-fallback-2026-07-01"`

  - `"fallback-credit-2026-06-01"`

  - `"fallback-credit-2026-07-01"`

  - `"agent-memory-2026-07-22"`

  - `"mid-conversation-tool-changes-2026-07-01"`

  - `"compact-2026-01-12"`

  - `"computer-use-2025-11-24"`

  - `"mcp-tunnels-2026-06-22"`

  - `"structured-outputs-2025-11-13"`

  - `"task-budgets-2026-03-13"`

  - `"thinking-display-updates-2026-08-18"`

  - `"mid-conversation-output-config-2026-07-01"`

  - `"thinking-binding-controls-2026-08-01"`

  - `"mid-conversation-system-clear-at-2026-08-21"`

  - `"compact-2026-09-04"`

  - `"inline-tools-2026-09-15"`

  - `"mcp-client-2026-09-15"`

  - `"ce-plugins-2026-09-01"`

  - `"spend-limit-reads-2026-09-26"`

  - `"telemetry-destinations-2026-08-11"`

  - `"webhooks-2026-10-07"`

  - `"admin-user-sign-out-2026-10-08"`

  - `"message-threads-2026-08-12"`

  - `"analytics-usage-cost-2026-08-24"`

  - `"experimental-claude-tag-2026-10-21"`

  - `"admin-ip-allowlist-2026-10-22"`

  - `"ce-claude-code-managed-settings-2026-10-06"`

  - `"ce-connectors-2026-09-16"`

  - `"ce-project-tags-2026-10-09"`

  - `"efs-2026-10-01"`

  - `"google-managed-data-controls-2026-09-01"`

  - `"mcp-client-2026-11-21"`

  - `"platform-efs-attestation-2026-11-05"`

  - `"resumption-2026-10-08"`

  - `"thinking-display-titles-2026-12-01"`

  - `"user-profiles-billing-2026-10-01"`

### Body parameters

- `mode: optional BetaClaudeCodeManagedSettingsModeParam`

  The new mode, as an object such as `{"type": "rbac_groups"}`.

  - `BetaClaudeCodeManagedSettingsOrganizationModeParam object`

    - `type: "organization"`

  - `BetaClaudeCodeManagedSettingsRBACGroupsModeParam object`

    - `type: "rbac_groups"`

- `rbac_group_order: optional array of string`

  Every RBAC Group that has settings, each listed once, in the new order, highest precedence first. Requires `rbac_group_order_version`.

- `rbac_group_order_version: optional string`

  The `rbac_group_order_version` from the read this change is based on. Requires `rbac_group_order`.

### Returns

- `BetaClaudeCodeManagedSettingsConfiguration object`

  - `type: "claude_code_managed_settings_configuration"`

    Always `claude_code_managed_settings_configuration`.

    default: claude_code_managed_settings_configuration

  - `mode: BetaClaudeCodeManagedSettingsMode`

    How the organization serves managed settings. In `organization` mode every member receives the organization settings, which are set in claude.ai. In `rbac_groups` mode each member receives the settings of the first RBAC Group in `rbac_group_order` that they belong to. A member in none of them receives the default settings, or no settings if no default is set.

    - `BetaClaudeCodeManagedSettingsOrganizationMode object`

      - `type: "organization"`

        Always `organization`.

        default: organization

    - `BetaClaudeCodeManagedSettingsRBACGroupsMode object`

      - `type: "rbac_groups"`

        Always `rbac_groups`.

        default: rbac_groups

  - `mode_updated_at: string or null`

    When the mode last changed, in RFC 3339 format, or `null` if it never has.

    format: date-time

  - `rbac_group_order: array of string`

    The ID of every RBAC Group with settings, deleted groups included, highest precedence first.

  - `rbac_group_order_version: string`

    An opaque version of `rbac_group_order`, which changes whenever the order does. Send it back with a new order.

### Errors

Any method can also return the general [HTTP errors](https://platform.claude.com/docs/en/api/errors?sdk=http).

Each code below is the value of `error.details.error_code` in the response body.

- `cmek_key_disabled` (HTTP status 400)

  The workspace's customer-managed encryption key is disabled or revoked. Re-enable the key, then retry.

- `request_body_timeout` (HTTP status 400)

  The request body did not finish arriving in time, so nothing was done. Send a smaller body, or send it over a faster connection.

- `settings_document_limit_exceeded` (HTTP status 400)

  The organization has reached its limit of settings documents, counting unused ones. An owner can remove unused documents in claude.ai. Deleting a group's settings or clearing the default settings also frees a document, if nothing else uses it. None of these works once the organization has also reached its settings history limit.

- `settings_history_limit_exceeded` (HTTP status 400)

  The organization has reached its settings history limit, a cap on stored versions of its settings documents. Nothing in the API or claude.ai lowers the count, so contact support. Creating or deleting group settings, creating or clearing the default settings, and reordering are refused. Changing the mode still works, unless it would copy the organization settings into a new default.

- `sandbox_egress_restricted` (HTTP status 403)

  The request came from a Claude sandbox with restricted network access, which is not allowed to make this request. Send it from outside the sandbox, or from a sandbox with unrestricted network access.

### Example

```bash
curl https://api.anthropic.com/v1/organizations/claude_code/managed_settings/configuration \
    -H 'Content-Type: application/json' \
    -H 'anthropic-version: 2026-10-21' \
    -H 'anthropic-beta: ce-claude-code-managed-settings-2026-10-06' \
    -H "Authorization: Bearer $ANTHROPIC_API_KEY" \
    -d '{}'
```

#### Response (200)

```json
{
  "mode": {
    "type": "organization"
  },
  "mode_updated_at": "2019-12-27T18:11:19.117Z",
  "rbac_group_order": [
    "rbac_group_012rppKaSVsmTo6NqRDXQXNF"
  ],
  "rbac_group_order_version": "rbac_group_order_version",
  "type": "claude_code_managed_settings_configuration"
}
```

## Domain types

### Beta Claude Code Managed Settings Configuration

- `BetaClaudeCodeManagedSettingsConfiguration object`

  - `type: "claude_code_managed_settings_configuration"`

    Always `claude_code_managed_settings_configuration`.

    default: claude_code_managed_settings_configuration

  - `mode: BetaClaudeCodeManagedSettingsMode`

    How the organization serves managed settings. In `organization` mode every member receives the organization settings, which are set in claude.ai. In `rbac_groups` mode each member receives the settings of the first RBAC Group in `rbac_group_order` that they belong to. A member in none of them receives the default settings, or no settings if no default is set.

    - `BetaClaudeCodeManagedSettingsOrganizationMode object`

      - `type: "organization"`

        Always `organization`.

        default: organization

    - `BetaClaudeCodeManagedSettingsRBACGroupsMode object`

      - `type: "rbac_groups"`

        Always `rbac_groups`.

        default: rbac_groups

  - `mode_updated_at: string or null`

    When the mode last changed, in RFC 3339 format, or `null` if it never has.

    format: date-time

  - `rbac_group_order: array of string`

    The ID of every RBAC Group with settings, deleted groups included, highest precedence first.

  - `rbac_group_order_version: string`

    An opaque version of `rbac_group_order`, which changes whenever the order does. Send it back with a new order.

### Beta Claude Code Managed Settings Mode

- `BetaClaudeCodeManagedSettingsMode = BetaClaudeCodeManagedSettingsOrganizationMode or BetaClaudeCodeManagedSettingsRBACGroupsMode`

  - `BetaClaudeCodeManagedSettingsOrganizationMode object`

    - `type: "organization"`

      Always `organization`.

      default: organization

  - `BetaClaudeCodeManagedSettingsRBACGroupsMode object`

    - `type: "rbac_groups"`

      Always `rbac_groups`.

      default: rbac_groups

### Beta Claude Code Managed Settings Mode Param

- `BetaClaudeCodeManagedSettingsModeParam = BetaClaudeCodeManagedSettingsOrganizationModeParam or BetaClaudeCodeManagedSettingsRBACGroupsModeParam`

  - `BetaClaudeCodeManagedSettingsOrganizationModeParam object`

    - `type: "organization"`

  - `BetaClaudeCodeManagedSettingsRBACGroupsModeParam object`

    - `type: "rbac_groups"`

### Beta Claude Code Managed Settings Organization Mode

- `BetaClaudeCodeManagedSettingsOrganizationMode object`

  - `type: "organization"`

    Always `organization`.

    default: organization

### Beta Claude Code Managed Settings Organization Mode Param

- `BetaClaudeCodeManagedSettingsOrganizationModeParam object`

  - `type: "organization"`

### Beta Claude Code Managed Settings RBAC Groups Mode

- `BetaClaudeCodeManagedSettingsRBACGroupsMode object`

  - `type: "rbac_groups"`

    Always `rbac_groups`.

    default: rbac_groups

### Beta Claude Code Managed Settings RBAC Groups Mode Param

- `BetaClaudeCodeManagedSettingsRBACGroupsModeParam object`

  - `type: "rbac_groups"`