---
title: Connector Request Blocks
url: https://platform.claude.com/docs/en/api/beta/organization/connector_request_blocks
---

# Connector Request Blocks

## List Connector Request Blocks

**GET** `/v1/organizations/connector_request_blocks`

List the organization's Connector Request Blocks, the most recently set first.

A Connector Request Block stops the organization's members from asking for one directory
connector in claude.ai. It is identified by `directory_connector.id` and has no ID of
its own. A block is set with the Set Connector Request Block endpoint, by denying a
Connector Request with `block`, or by an owner who declines the connector with a block
in claude.ai, and it does not expire. It is removed with the Delete Connector Request
Block endpoint, by approving the connector's Connector Request, or when an owner enables
the connector in claude.ai. A block can exist for a connector that nobody asked for,
and is independent of a Connector Request's `status`.

**Accepted credentials:** an Admin API key with the `read:connectors` or `read:org_audit` scope, or a Compliance Access Key with the `read:compliance_org_data` scope. That scope is accepted only while the Compliance API is enabled.

Every request must include the beta header `anthropic-beta: ce-connectors-2026-09-16`. A request without it returns `404`, exactly as if the endpoint did not exist. The Connectors API is in beta and is available to Claude Enterprise organizations only. It is not available to Claude Platform (Claude Console) organizations, or to organizations with HIPAA readiness enabled.

### Query parameters

- `limit: optional number`

  Page size; default 20, max 1000.

  default: 20, minimum: 1, maximum: 1000

- `organization_id: optional string`

  For a `read:compliance_org_data` or `read:org_audit` key created for all of a parent organization's linked organizations: a child organization of that parent to read instead of the organization the key was created in, given as the organization's UUID or its `org_`-prefixed ID. A value that is neither returns a 400; an organization that is not a child of the key's parent, or where the Connectors API is not available, returns a 404. Any other key may pass only its own organization's ID here; another organization returns a 404. A key with no organization of its own must always pass `organization_id`.

- `page: optional string`

  Opaque cursor from a previous response's `next_page`.

### Headers

- `"anthropic-beta": array of AnthropicBeta`

  This endpoint is in beta: requests must send `ce-connectors-2026-09-16` in this header.

  - `string`

  - `"computer-use-2024-10-22"`

  - `"computer-use-2025-01-24"`

  - `"output-128k-2025-02-19"`

  - `"mcp-client-2025-04-04"`

  - `"mcp-client-2025-11-20"`

  - `"dev-full-thinking-2025-05-14"`

  - `"interleaved-thinking-2025-05-14"`

  - `"code-execution-2025-05-22"`

  - `"context-1m-2025-08-07"`

  - `"context-management-2025-06-27"`

  - `"model-context-window-exceeded-2025-08-26"`

  - `"fast-mode-2026-02-01"`

  - `"output-300k-2026-03-24"`

  - `"user-profiles-2026-03-24"`

  - `"user-profiles-2026-08-18"`

  - `"user-profiles-2026-09-04"`

  - `"advisor-tool-2026-03-01"`

  - `"managed-agents-2026-04-01"`

  - `"dreaming-2026-04-21"`

  - `"thinking-token-count-2026-05-13"`

  - `"server-side-fallback-2026-06-01"`

  - `"server-side-fallback-2026-07-01"`

  - `"fallback-credit-2026-06-01"`

  - `"fallback-credit-2026-07-01"`

  - `"agent-memory-2026-07-22"`

  - `"mid-conversation-tool-changes-2026-07-01"`

  - `"compact-2026-01-12"`

  - `"computer-use-2025-11-24"`

  - `"mcp-tunnels-2026-06-22"`

  - `"structured-outputs-2025-11-13"`

  - `"task-budgets-2026-03-13"`

  - `"thinking-display-updates-2026-08-18"`

  - `"mid-conversation-output-config-2026-07-01"`

  - `"thinking-binding-controls-2026-08-01"`

  - `"mid-conversation-system-clear-at-2026-08-21"`

  - `"compact-2026-09-04"`

  - `"inline-tools-2026-09-15"`

  - `"mcp-client-2026-09-15"`

  - `"ce-plugins-2026-09-01"`

  - `"spend-limit-reads-2026-09-26"`

  - `"telemetry-destinations-2026-08-11"`

  - `"webhooks-2026-10-07"`

  - `"admin-user-sign-out-2026-10-08"`

  - `"message-threads-2026-08-12"`

  - `"analytics-usage-cost-2026-08-24"`

  - `"experimental-claude-tag-2026-10-21"`

  - `"admin-ip-allowlist-2026-10-22"`

  - `"ce-claude-code-managed-settings-2026-10-06"`

  - `"ce-connectors-2026-09-16"`

  - `"ce-project-tags-2026-10-09"`

  - `"efs-2026-10-01"`

  - `"google-managed-data-controls-2026-09-01"`

  - `"mcp-client-2026-11-21"`

  - `"platform-efs-attestation-2026-11-05"`

  - `"resumption-2026-10-08"`

  - `"thinking-display-titles-2026-12-01"`

  - `"user-profiles-billing-2026-10-01"`

### Returns

- `data: array of BetaConnectorRequestBlock`

  - `type: "connector_request_block"`

    Object type. Always `connector_request_block`.

    default: connector_request_block

  - `created_at: string`

    RFC 3339 datetime string: when the block was last set. Setting a block through this API when one is already present does not change it, and an owner who declines the connector with a block again in claude.ai moves it.

    format: date-time

  - `directory_connector: BetaDirectoryConnector`

    The blocked directory connector. When the connector directory does not show the listing to the organization, only `id` is set.

    - `type: "directory_connector"`

      Object type. Always `directory_connector`.

      default: directory_connector

    - `id: string`

      Tagged ID of the directory listing (`mcpd_` prefix). The same for every organization; distinct from the `mcpsrv_` ID an organization's enabled connector has.

    - `description: string or null`

      The listing's one-line description; null when the listing gives none, or once delisted.

    - `directory_url: string or null`

      The listing's page in the connector directory on claude.ai; null when the listing has no page yet, or once delisted.

    - `name: string or null`

      The listing's display name as members see it; when the directory no longer lists the connector, the name it last gave it, or null.

    - `url: string or null`

      The origin (scheme://host[:port]) of the server's URL, never its path or query; null when the listing has no fixed URL (none, or one chosen at enable time), or once delisted.

- `next_page: string or null`

  Token to provide in as `page` in the subsequent request to retrieve the next page of data.

### Example

```bash
curl https://api.anthropic.com/v1/organizations/connector_request_blocks \
    -H 'anthropic-version: 2026-10-21' \
    -H 'anthropic-beta: ce-connectors-2026-09-16' \
    -H "Authorization: Bearer $ANTHROPIC_API_KEY"
```

#### Response (200)

```json
{
  "data": [
    {
      "created_at": "2019-12-27T18:11:19.117Z",
      "directory_connector": {
        "id": "id",
        "description": "description",
        "directory_url": "directory_url",
        "name": "name",
        "type": "directory_connector",
        "url": "url"
      },
      "type": "connector_request_block"
    }
  ],
  "next_page": "next_page"
}
```

## Get Connector Request Block

**GET** `/v1/organizations/connector_request_blocks/{directory_connector_id}`

Retrieve the organization's Connector Request Block for one directory connector.

Returns `404` when the connector is not blocked.

**Accepted credentials:** an Admin API key with the `read:connectors` or `read:org_audit` scope, or a Compliance Access Key with the `read:compliance_org_data` scope. That scope is accepted only while the Compliance API is enabled.

Every request must include the beta header `anthropic-beta: ce-connectors-2026-09-16`. A request without it returns `404`, exactly as if the endpoint did not exist. The Connectors API is in beta and is available to Claude Enterprise organizations only. It is not available to Claude Platform (Claude Console) organizations, or to organizations with HIPAA readiness enabled.

### Path parameters

- `directory_connector_id: string`

  ID of the connector's listing in the connector directory (prefixed `mcpd_`), the same ID as `directory_connector.id` on Connector Requests and Connector Request Blocks.

### Query parameters

- `organization_id: optional string`

  For a `read:compliance_org_data` or `read:org_audit` key created for all of a parent organization's linked organizations: a child organization of that parent to read instead of the organization the key was created in, given as the organization's UUID or its `org_`-prefixed ID. A value that is neither returns a 400; an organization that is not a child of the key's parent, or where the Connectors API is not available, returns a 404. Any other key may pass only its own organization's ID here; another organization returns a 404. A key with no organization of its own must always pass `organization_id`.

### Headers

- `"anthropic-beta": array of AnthropicBeta`

  This endpoint is in beta: requests must send `ce-connectors-2026-09-16` in this header.

  - `string`

  - `"computer-use-2024-10-22"`

  - `"computer-use-2025-01-24"`

  - `"output-128k-2025-02-19"`

  - `"mcp-client-2025-04-04"`

  - `"mcp-client-2025-11-20"`

  - `"dev-full-thinking-2025-05-14"`

  - `"interleaved-thinking-2025-05-14"`

  - `"code-execution-2025-05-22"`

  - `"context-1m-2025-08-07"`

  - `"context-management-2025-06-27"`

  - `"model-context-window-exceeded-2025-08-26"`

  - `"fast-mode-2026-02-01"`

  - `"output-300k-2026-03-24"`

  - `"user-profiles-2026-03-24"`

  - `"user-profiles-2026-08-18"`

  - `"user-profiles-2026-09-04"`

  - `"advisor-tool-2026-03-01"`

  - `"managed-agents-2026-04-01"`

  - `"dreaming-2026-04-21"`

  - `"thinking-token-count-2026-05-13"`

  - `"server-side-fallback-2026-06-01"`

  - `"server-side-fallback-2026-07-01"`

  - `"fallback-credit-2026-06-01"`

  - `"fallback-credit-2026-07-01"`

  - `"agent-memory-2026-07-22"`

  - `"mid-conversation-tool-changes-2026-07-01"`

  - `"compact-2026-01-12"`

  - `"computer-use-2025-11-24"`

  - `"mcp-tunnels-2026-06-22"`

  - `"structured-outputs-2025-11-13"`

  - `"task-budgets-2026-03-13"`

  - `"thinking-display-updates-2026-08-18"`

  - `"mid-conversation-output-config-2026-07-01"`

  - `"thinking-binding-controls-2026-08-01"`

  - `"mid-conversation-system-clear-at-2026-08-21"`

  - `"compact-2026-09-04"`

  - `"inline-tools-2026-09-15"`

  - `"mcp-client-2026-09-15"`

  - `"ce-plugins-2026-09-01"`

  - `"spend-limit-reads-2026-09-26"`

  - `"telemetry-destinations-2026-08-11"`

  - `"webhooks-2026-10-07"`

  - `"admin-user-sign-out-2026-10-08"`

  - `"message-threads-2026-08-12"`

  - `"analytics-usage-cost-2026-08-24"`

  - `"experimental-claude-tag-2026-10-21"`

  - `"admin-ip-allowlist-2026-10-22"`

  - `"ce-claude-code-managed-settings-2026-10-06"`

  - `"ce-connectors-2026-09-16"`

  - `"ce-project-tags-2026-10-09"`

  - `"efs-2026-10-01"`

  - `"google-managed-data-controls-2026-09-01"`

  - `"mcp-client-2026-11-21"`

  - `"platform-efs-attestation-2026-11-05"`

  - `"resumption-2026-10-08"`

  - `"thinking-display-titles-2026-12-01"`

  - `"user-profiles-billing-2026-10-01"`

### Returns

- `BetaConnectorRequestBlock object`

  Stops the organization's members from asking for one directory connector. It has
  no ID of its own and is addressed by `directory_connector.id`.

  - `type: "connector_request_block"`

    Object type. Always `connector_request_block`.

    default: connector_request_block

  - `created_at: string`

    RFC 3339 datetime string: when the block was last set. Setting a block through this API when one is already present does not change it, and an owner who declines the connector with a block again in claude.ai moves it.

    format: date-time

  - `directory_connector: BetaDirectoryConnector`

    The blocked directory connector. When the connector directory does not show the listing to the organization, only `id` is set.

    - `type: "directory_connector"`

      Object type. Always `directory_connector`.

      default: directory_connector

    - `id: string`

      Tagged ID of the directory listing (`mcpd_` prefix). The same for every organization; distinct from the `mcpsrv_` ID an organization's enabled connector has.

    - `description: string or null`

      The listing's one-line description; null when the listing gives none, or once delisted.

    - `directory_url: string or null`

      The listing's page in the connector directory on claude.ai; null when the listing has no page yet, or once delisted.

    - `name: string or null`

      The listing's display name as members see it; when the directory no longer lists the connector, the name it last gave it, or null.

    - `url: string or null`

      The origin (scheme://host[:port]) of the server's URL, never its path or query; null when the listing has no fixed URL (none, or one chosen at enable time), or once delisted.

### Example

```bash
curl https://api.anthropic.com/v1/organizations/connector_request_blocks/$DIRECTORY_CONNECTOR_ID \
    -H 'anthropic-version: 2026-10-21' \
    -H 'anthropic-beta: ce-connectors-2026-09-16' \
    -H "Authorization: Bearer $ANTHROPIC_API_KEY"
```

#### Response (200)

```json
{
  "created_at": "2019-12-27T18:11:19.117Z",
  "directory_connector": {
    "id": "id",
    "description": "description",
    "directory_url": "directory_url",
    "name": "name",
    "type": "directory_connector",
    "url": "url"
  },
  "type": "connector_request_block"
}
```

## Set Connector Request Block

**POST** `/v1/organizations/connector_request_blocks/{directory_connector_id}`

Block one directory connector for the organization, whether or not any member asked
for it.

Members can no longer ask for the connector, and every member waiting on it is denied,
as the Deny Connector Request endpoint does. The block is set whatever the Connector
Request's `status`. A block that is already present is left as it is and returned. Only
a connector that the connector directory lists and shows to the organization can be
blocked with this endpoint, and any other returns `404`. To block one that it no longer
shows, deny its Connector Request with `block`. A block on a connector that the
organization has enabled takes effect once the connector is removed.

Setting a block is done in steps that each take effect on their own. A `503` means the
call may have stopped part of the way: members it denied stay denied, no block was
recorded, and repeating the call finishes it. A `503` with error code
`block_not_recorded` means that every waiting member was denied but the block was not
recorded. Repeat the call to finish. If the directory has stopped showing the
connector meanwhile, the repeat returns `404`, and denying its Connector Request with
`block` sets the block instead.

**Accepted credentials:** an Admin API key with the `write:connector_requests` scope.

Every request must include the beta header `anthropic-beta: ce-connectors-2026-09-16`. A request without it returns `404`, exactly as if the endpoint did not exist. The Connectors API is in beta and is available to Claude Enterprise organizations only. It is not available to Claude Platform (Claude Console) organizations, or to organizations with HIPAA readiness enabled.

### Path parameters

- `directory_connector_id: string`

  ID of the connector's listing in the connector directory (prefixed `mcpd_`), the same ID as `directory_connector.id` on Connector Requests and Connector Request Blocks.

### Headers

- `"anthropic-beta": array of AnthropicBeta`

  This endpoint is in beta: requests must send `ce-connectors-2026-09-16` in this header.

  - `string`

  - `"computer-use-2024-10-22"`

  - `"computer-use-2025-01-24"`

  - `"output-128k-2025-02-19"`

  - `"mcp-client-2025-04-04"`

  - `"mcp-client-2025-11-20"`

  - `"dev-full-thinking-2025-05-14"`

  - `"interleaved-thinking-2025-05-14"`

  - `"code-execution-2025-05-22"`

  - `"context-1m-2025-08-07"`

  - `"context-management-2025-06-27"`

  - `"model-context-window-exceeded-2025-08-26"`

  - `"fast-mode-2026-02-01"`

  - `"output-300k-2026-03-24"`

  - `"user-profiles-2026-03-24"`

  - `"user-profiles-2026-08-18"`

  - `"user-profiles-2026-09-04"`

  - `"advisor-tool-2026-03-01"`

  - `"managed-agents-2026-04-01"`

  - `"dreaming-2026-04-21"`

  - `"thinking-token-count-2026-05-13"`

  - `"server-side-fallback-2026-06-01"`

  - `"server-side-fallback-2026-07-01"`

  - `"fallback-credit-2026-06-01"`

  - `"fallback-credit-2026-07-01"`

  - `"agent-memory-2026-07-22"`

  - `"mid-conversation-tool-changes-2026-07-01"`

  - `"compact-2026-01-12"`

  - `"computer-use-2025-11-24"`

  - `"mcp-tunnels-2026-06-22"`

  - `"structured-outputs-2025-11-13"`

  - `"task-budgets-2026-03-13"`

  - `"thinking-display-updates-2026-08-18"`

  - `"mid-conversation-output-config-2026-07-01"`

  - `"thinking-binding-controls-2026-08-01"`

  - `"mid-conversation-system-clear-at-2026-08-21"`

  - `"compact-2026-09-04"`

  - `"inline-tools-2026-09-15"`

  - `"mcp-client-2026-09-15"`

  - `"ce-plugins-2026-09-01"`

  - `"spend-limit-reads-2026-09-26"`

  - `"telemetry-destinations-2026-08-11"`

  - `"webhooks-2026-10-07"`

  - `"admin-user-sign-out-2026-10-08"`

  - `"message-threads-2026-08-12"`

  - `"analytics-usage-cost-2026-08-24"`

  - `"experimental-claude-tag-2026-10-21"`

  - `"admin-ip-allowlist-2026-10-22"`

  - `"ce-claude-code-managed-settings-2026-10-06"`

  - `"ce-connectors-2026-09-16"`

  - `"ce-project-tags-2026-10-09"`

  - `"efs-2026-10-01"`

  - `"google-managed-data-controls-2026-09-01"`

  - `"mcp-client-2026-11-21"`

  - `"platform-efs-attestation-2026-11-05"`

  - `"resumption-2026-10-08"`

  - `"thinking-display-titles-2026-12-01"`

  - `"user-profiles-billing-2026-10-01"`

### Returns

- `BetaConnectorRequestBlock object`

  Stops the organization's members from asking for one directory connector. It has
  no ID of its own and is addressed by `directory_connector.id`.

  - `type: "connector_request_block"`

    Object type. Always `connector_request_block`.

    default: connector_request_block

  - `created_at: string`

    RFC 3339 datetime string: when the block was last set. Setting a block through this API when one is already present does not change it, and an owner who declines the connector with a block again in claude.ai moves it.

    format: date-time

  - `directory_connector: BetaDirectoryConnector`

    The blocked directory connector. When the connector directory does not show the listing to the organization, only `id` is set.

    - `type: "directory_connector"`

      Object type. Always `directory_connector`.

      default: directory_connector

    - `id: string`

      Tagged ID of the directory listing (`mcpd_` prefix). The same for every organization; distinct from the `mcpsrv_` ID an organization's enabled connector has.

    - `description: string or null`

      The listing's one-line description; null when the listing gives none, or once delisted.

    - `directory_url: string or null`

      The listing's page in the connector directory on claude.ai; null when the listing has no page yet, or once delisted.

    - `name: string or null`

      The listing's display name as members see it; when the directory no longer lists the connector, the name it last gave it, or null.

    - `url: string or null`

      The origin (scheme://host[:port]) of the server's URL, never its path or query; null when the listing has no fixed URL (none, or one chosen at enable time), or once delisted.

### Errors

Any method can also return the general [HTTP errors](https://platform.claude.com/docs/en/api/errors?sdk=http).

Each code below is the value of `error.details.error_code` in the response body.

- `sandbox_egress_restricted` (HTTP status 403)

  The request came from a Claude sandbox with restricted network access, which is not allowed to make this request. Send it from outside the sandbox, or from a sandbox with unrestricted network access.

- `block_not_recorded` (HTTP status 503)

  The members waiting on the connector were denied, but the Connector Request Block could not be recorded. Repeat the request to finish.

### Example

```bash
curl https://api.anthropic.com/v1/organizations/connector_request_blocks/$DIRECTORY_CONNECTOR_ID \
    -X POST \
    -H 'Content-Length: 0' \
    -H 'anthropic-version: 2026-10-21' \
    -H 'anthropic-beta: ce-connectors-2026-09-16' \
    -H "Authorization: Bearer $ANTHROPIC_API_KEY"
```

#### Response (200)

```json
{
  "created_at": "2019-12-27T18:11:19.117Z",
  "directory_connector": {
    "id": "id",
    "description": "description",
    "directory_url": "directory_url",
    "name": "name",
    "type": "directory_connector",
    "url": "url"
  },
  "type": "connector_request_block"
}
```

## Delete Connector Request Block

**DELETE** `/v1/organizations/connector_request_blocks/{directory_connector_id}`

Remove the organization's Connector Request Block for one directory connector, so that
members can ask for the connector again.

Nothing else changes: members waiting on the connector keep waiting, and the connector
is not enabled. Returns `404` when the connector is not blocked, including when its
block was already removed.

**Accepted credentials:** an Admin API key with the `write:connector_requests` scope.

Every request must include the beta header `anthropic-beta: ce-connectors-2026-09-16`. A request without it returns `404`, exactly as if the endpoint did not exist. The Connectors API is in beta and is available to Claude Enterprise organizations only. It is not available to Claude Platform (Claude Console) organizations, or to organizations with HIPAA readiness enabled.

### Path parameters

- `directory_connector_id: string`

  ID of the connector's listing in the connector directory (prefixed `mcpd_`), the same ID as `directory_connector.id` on Connector Requests and Connector Request Blocks.

### Headers

- `"anthropic-beta": array of AnthropicBeta`

  This endpoint is in beta: requests must send `ce-connectors-2026-09-16` in this header.

  - `string`

  - `"computer-use-2024-10-22"`

  - `"computer-use-2025-01-24"`

  - `"output-128k-2025-02-19"`

  - `"mcp-client-2025-04-04"`

  - `"mcp-client-2025-11-20"`

  - `"dev-full-thinking-2025-05-14"`

  - `"interleaved-thinking-2025-05-14"`

  - `"code-execution-2025-05-22"`

  - `"context-1m-2025-08-07"`

  - `"context-management-2025-06-27"`

  - `"model-context-window-exceeded-2025-08-26"`

  - `"fast-mode-2026-02-01"`

  - `"output-300k-2026-03-24"`

  - `"user-profiles-2026-03-24"`

  - `"user-profiles-2026-08-18"`

  - `"user-profiles-2026-09-04"`

  - `"advisor-tool-2026-03-01"`

  - `"managed-agents-2026-04-01"`

  - `"dreaming-2026-04-21"`

  - `"thinking-token-count-2026-05-13"`

  - `"server-side-fallback-2026-06-01"`

  - `"server-side-fallback-2026-07-01"`

  - `"fallback-credit-2026-06-01"`

  - `"fallback-credit-2026-07-01"`

  - `"agent-memory-2026-07-22"`

  - `"mid-conversation-tool-changes-2026-07-01"`

  - `"compact-2026-01-12"`

  - `"computer-use-2025-11-24"`

  - `"mcp-tunnels-2026-06-22"`

  - `"structured-outputs-2025-11-13"`

  - `"task-budgets-2026-03-13"`

  - `"thinking-display-updates-2026-08-18"`

  - `"mid-conversation-output-config-2026-07-01"`

  - `"thinking-binding-controls-2026-08-01"`

  - `"mid-conversation-system-clear-at-2026-08-21"`

  - `"compact-2026-09-04"`

  - `"inline-tools-2026-09-15"`

  - `"mcp-client-2026-09-15"`

  - `"ce-plugins-2026-09-01"`

  - `"spend-limit-reads-2026-09-26"`

  - `"telemetry-destinations-2026-08-11"`

  - `"webhooks-2026-10-07"`

  - `"admin-user-sign-out-2026-10-08"`

  - `"message-threads-2026-08-12"`

  - `"analytics-usage-cost-2026-08-24"`

  - `"experimental-claude-tag-2026-10-21"`

  - `"admin-ip-allowlist-2026-10-22"`

  - `"ce-claude-code-managed-settings-2026-10-06"`

  - `"ce-connectors-2026-09-16"`

  - `"ce-project-tags-2026-10-09"`

  - `"efs-2026-10-01"`

  - `"google-managed-data-controls-2026-09-01"`

  - `"mcp-client-2026-11-21"`

  - `"platform-efs-attestation-2026-11-05"`

  - `"resumption-2026-10-08"`

  - `"thinking-display-titles-2026-12-01"`

  - `"user-profiles-billing-2026-10-01"`

### Returns

- `BetaDeletedConnectorRequestBlock object`

  - `type: "connector_request_block_deleted"`

    Object type. Always `connector_request_block_deleted`.

    default: connector_request_block_deleted

  - `directory_connector_id: string`

    The directory connector whose block was removed (prefixed `mcpd_`).

### Errors

Any method can also return the general [HTTP errors](https://platform.claude.com/docs/en/api/errors?sdk=http).

Each code below is the value of `error.details.error_code` in the response body.

- `sandbox_egress_restricted` (HTTP status 403)

  The request came from a Claude sandbox with restricted network access, which is not allowed to make this request. Send it from outside the sandbox, or from a sandbox with unrestricted network access.

### Example

```bash
curl https://api.anthropic.com/v1/organizations/connector_request_blocks/$DIRECTORY_CONNECTOR_ID \
    -X DELETE \
    -H 'anthropic-version: 2026-10-21' \
    -H 'anthropic-beta: ce-connectors-2026-09-16' \
    -H "Authorization: Bearer $ANTHROPIC_API_KEY"
```

#### Response (200)

```json
{
  "directory_connector_id": "directory_connector_id",
  "type": "connector_request_block_deleted"
}
```

## Domain types

### Beta Block Not Recorded Error Details

- `BetaBlockNotRecordedErrorDetails object`

  - `error_code: "block_not_recorded"`

### Beta Block Not Removed Error Details

- `BetaBlockNotRemovedErrorDetails object`

  - `error_code: "block_not_removed"`

### Beta Connector Request Block

- `BetaConnectorRequestBlock object`

  Stops the organization's members from asking for one directory connector. It has
  no ID of its own and is addressed by `directory_connector.id`.

  - `type: "connector_request_block"`

    Object type. Always `connector_request_block`.

    default: connector_request_block

  - `created_at: string`

    RFC 3339 datetime string: when the block was last set. Setting a block through this API when one is already present does not change it, and an owner who declines the connector with a block again in claude.ai moves it.

    format: date-time

  - `directory_connector: BetaDirectoryConnector`

    The blocked directory connector. When the connector directory does not show the listing to the organization, only `id` is set.

    - `type: "directory_connector"`

      Object type. Always `directory_connector`.

      default: directory_connector

    - `id: string`

      Tagged ID of the directory listing (`mcpd_` prefix). The same for every organization; distinct from the `mcpsrv_` ID an organization's enabled connector has.

    - `description: string or null`

      The listing's one-line description; null when the listing gives none, or once delisted.

    - `directory_url: string or null`

      The listing's page in the connector directory on claude.ai; null when the listing has no page yet, or once delisted.

    - `name: string or null`

      The listing's display name as members see it; when the directory no longer lists the connector, the name it last gave it, or null.

    - `url: string or null`

      The origin (scheme://host[:port]) of the server's URL, never its path or query; null when the listing has no fixed URL (none, or one chosen at enable time), or once delisted.

### Beta Deleted Connector Request Block

- `BetaDeletedConnectorRequestBlock object`

  - `type: "connector_request_block_deleted"`

    Object type. Always `connector_request_block_deleted`.

    default: connector_request_block_deleted

  - `directory_connector_id: string`

    The directory connector whose block was removed (prefixed `mcpd_`).

## Errors

### block_not_recorded

HTTP status 503

- `error_code: "block_not_recorded"`

  The members waiting on the connector were denied, but the Connector Request Block could not be recorded. Repeat the request to finish.

  - `details: BetaBlockNotRecordedErrorDetails`

    - `error_code: "block_not_recorded"`

### block_not_removed

HTTP status 503

- `error_code: "block_not_removed"`

  The connector was enabled and the Connector Request approved, but its Connector Request Block could not be removed. Repeat the request, or delete the block, to finish.

  - `details: BetaBlockNotRemovedErrorDetails`

    - `error_code: "block_not_removed"`