---
title: Connector Requests
url: https://platform.claude.com/docs/en/api/beta/organization/connector_requests
---

# Connector Requests

## List Connector Requests

**GET** `/v1/organizations/connector_requests`

List the organization's Connector Requests, the most recently requested first.

A Connector Request gathers the requests that the organization's members make, in
claude.ai's connector directory, for one connector. There is one per directory connector
that a current member has asked for, identified by `directory_connector.id`, with no ID
of its own. Its `status` is `pending` while any member is waiting for a decision, and
otherwise reports the most recent decision, made through this API or by an owner in
claude.ai. When a member asks again after a decision, the same Connector Request
returns to `pending`. Only current members' requests count: when a member leaves,
their requests stop counting, and a Connector Request with no requester left is no
longer returned.

Filters combine, and apply again on every page, so a Connector Request decided while
you page through `status[]=pending` drops out of later pages, and one asked for again
while you page can appear twice or be skipped. A recent decision or block change,
made through this API or in claude.ai, may not show in reads right away.

**Accepted credentials:** an Admin API key with the `read:connectors` or `read:org_audit` scope, or a Compliance Access Key with the `read:compliance_org_data` scope. That scope is accepted only while the Compliance API is enabled.

Every request must include the beta header `anthropic-beta: ce-connectors-2026-09-16`. A request without it returns `404`, exactly as if the endpoint did not exist. The Connectors API is in beta and is available to Claude Enterprise organizations only. It is not available to Claude Platform (Claude Console) organizations, or to organizations with HIPAA readiness enabled.

### Query parameters

- `"actor_ids[]": optional array of string`

  Only the Connector Requests these members asked for (user IDs, prefixed `user_`); at most 100.

- `"directory_connector_ids[]": optional array of string`

  Only the Connector Requests for these directory connectors (prefixed `mcpd_`); at most 100.

- `limit: optional number`

  Page size; default 20, max 100.

  default: 20, minimum: 1, maximum: 100

- `organization_id: optional string`

  For a `read:compliance_org_data` or `read:org_audit` key created for all of a parent organization's linked organizations: a child organization of that parent to read instead of the organization the key was created in, given as the organization's UUID or its `org_`-prefixed ID. A value that is neither returns a 400; an organization that is not a child of the key's parent, or where the Connectors API is not available, returns a 404. Any other key may pass only its own organization's ID here; another organization returns a 404. A key with no organization of its own must always pass `organization_id`.

- `page: optional string`

  Opaque cursor from a previous response's `next_page`.

- `"status[]": optional array of BetaConnectorRequestStatus`

  Only Connector Requests with these statuses. Omit for all.

  - `"approved"`

  - `"denied"`

  - `"pending"`

### Headers

- `"anthropic-beta": array of AnthropicBeta`

  This endpoint is in beta: requests must send `ce-connectors-2026-09-16` in this header.

  - `string`

  - `"computer-use-2024-10-22"`

  - `"computer-use-2025-01-24"`

  - `"output-128k-2025-02-19"`

  - `"mcp-client-2025-04-04"`

  - `"mcp-client-2025-11-20"`

  - `"dev-full-thinking-2025-05-14"`

  - `"interleaved-thinking-2025-05-14"`

  - `"code-execution-2025-05-22"`

  - `"context-1m-2025-08-07"`

  - `"context-management-2025-06-27"`

  - `"model-context-window-exceeded-2025-08-26"`

  - `"fast-mode-2026-02-01"`

  - `"output-300k-2026-03-24"`

  - `"user-profiles-2026-03-24"`

  - `"user-profiles-2026-08-18"`

  - `"user-profiles-2026-09-04"`

  - `"advisor-tool-2026-03-01"`

  - `"managed-agents-2026-04-01"`

  - `"dreaming-2026-04-21"`

  - `"thinking-token-count-2026-05-13"`

  - `"server-side-fallback-2026-06-01"`

  - `"server-side-fallback-2026-07-01"`

  - `"fallback-credit-2026-06-01"`

  - `"fallback-credit-2026-07-01"`

  - `"agent-memory-2026-07-22"`

  - `"mid-conversation-tool-changes-2026-07-01"`

  - `"compact-2026-01-12"`

  - `"computer-use-2025-11-24"`

  - `"mcp-tunnels-2026-06-22"`

  - `"structured-outputs-2025-11-13"`

  - `"task-budgets-2026-03-13"`

  - `"thinking-display-updates-2026-08-18"`

  - `"mid-conversation-output-config-2026-07-01"`

  - `"thinking-binding-controls-2026-08-01"`

  - `"mid-conversation-system-clear-at-2026-08-21"`

  - `"compact-2026-09-04"`

  - `"inline-tools-2026-09-15"`

  - `"mcp-client-2026-09-15"`

  - `"ce-plugins-2026-09-01"`

  - `"spend-limit-reads-2026-09-26"`

  - `"telemetry-destinations-2026-08-11"`

  - `"webhooks-2026-10-07"`

  - `"admin-user-sign-out-2026-10-08"`

  - `"message-threads-2026-08-12"`

  - `"analytics-usage-cost-2026-08-24"`

  - `"experimental-claude-tag-2026-10-21"`

  - `"admin-ip-allowlist-2026-10-22"`

  - `"ce-claude-code-managed-settings-2026-10-06"`

  - `"ce-connectors-2026-09-16"`

  - `"ce-project-tags-2026-10-09"`

  - `"efs-2026-10-01"`

  - `"google-managed-data-controls-2026-09-01"`

  - `"mcp-client-2026-11-21"`

  - `"platform-efs-attestation-2026-11-05"`

  - `"resumption-2026-10-08"`

  - `"thinking-display-titles-2026-12-01"`

  - `"user-profiles-billing-2026-10-01"`

### Returns

- `data: array of BetaConnectorRequest`

  - `type: "connector_request"`

    Object type. Always `connector_request`.

    default: connector_request

  - `blocked: boolean`

    Whether a Connector Request Block is set on the connector, so that members cannot ask for it.

  - `connector_id: string or null`

    ID of the organization's Connector for this listing (prefixed `mcpsrv_`), however it was added. null while the organization has none, including after it removed one.

  - `created_at: string`

    RFC 3339 datetime string: when the earliest of its current requesters asked.

    format: date-time

  - `directory_connector: BetaDirectoryConnector`

    The directory connector the members asked for.

    - `type: "directory_connector"`

      Object type. Always `directory_connector`.

      default: directory_connector

    - `id: string`

      Tagged ID of the directory listing (`mcpd_` prefix). The same for every organization; distinct from the `mcpsrv_` ID an organization's enabled connector has.

    - `description: string or null`

      The listing's one-line description; null when the listing gives none, or once delisted.

    - `directory_url: string or null`

      The listing's page in the connector directory on claude.ai; null when the listing has no page yet, or once delisted.

    - `name: string or null`

      The listing's display name as members see it; when the directory no longer lists the connector, the name it last gave it, or null.

    - `url: string or null`

      The origin (scheme://host[:port]) of the server's URL, never its path or query; null when the listing has no fixed URL (none, or one chosen at enable time), or once delisted.

  - `latest_requested_at: string`

    RFC 3339 datetime string: when a member most recently asked.

    format: date-time

  - `resolution_id: string or null`

    Identifies the decision that `status` reports (prefixed `rsln_`); the same on every requester that decision answered. null while `pending`, or when that decision was made before decisions had identifiers.

  - `resolved_at: string or null`

    RFC 3339 datetime string: when the decision that `status` reports was made; null while `pending`.

    format: date-time

  - `resolved_by: BetaConnectorRequestResolvedBy or null`

    Who made the decision that `status` reports: an `api_actor` for an Admin API key, named even after the key is deleted, or a `user_actor` for an owner in claude.ai. null while `pending`, when the deciding owner has left the organization or deleted their account, or when Anthropic enabled the connector.

    - `BetaConnectorUserActor object`

      A member of the organization, by identity only: their user ID, name and
      email address.

      - `type: "user_actor"`

        Actor type. Always `user_actor`.

        default: user_actor

      - `email_address: string or null`

        The member's email address; null if the account was deleted.

      - `name: string or null`

        The member's full name; null if not set or the account was deleted.

      - `user_id: string`

        Tagged ID of the user (`user_` prefix).

    - `BetaConnectorAPIActor object`

      The Admin API key that acted, identified by its ID.

      - `type: "api_actor"`

        Actor type. Always `api_actor`.

        default: api_actor

      - `api_key_id: string`

        Tagged ID of the API key (`apikey_` prefix).

  - `status: BetaConnectorRequestStatus`

    `pending` while any member is waiting for a decision; otherwise the most recent decision, `approved` or `denied`, whether made through this API or in claude.ai. It reports the requests, not whether the connector is enabled now.

    - `"approved"`

    - `"denied"`

    - `"pending"`

- `next_page: string or null`

  Token to provide in as `page` in the subsequent request to retrieve the next page of data.

### Errors

Any method can also return the general [HTTP errors](https://platform.claude.com/docs/en/api/errors?sdk=http).

Each code below is the value of `error.details.error_code` in the response body.

- `too_many_connector_requests` (HTTP status 400)

  There are more connector requests than this endpoint can read in one call, and retrying will not help. The message says which filter, if any, narrows the call.

### Example

```bash
curl https://api.anthropic.com/v1/organizations/connector_requests \
    -H 'anthropic-version: 2026-10-21' \
    -H 'anthropic-beta: ce-connectors-2026-09-16' \
    -H "Authorization: Bearer $ANTHROPIC_API_KEY"
```

#### Response (200)

```json
{
  "data": [
    {
      "blocked": true,
      "connector_id": "connector_id",
      "created_at": "2019-12-27T18:11:19.117Z",
      "directory_connector": {
        "id": "id",
        "description": "description",
        "directory_url": "directory_url",
        "name": "name",
        "type": "directory_connector",
        "url": "url"
      },
      "latest_requested_at": "2019-12-27T18:11:19.117Z",
      "resolution_id": "resolution_id",
      "resolved_at": "2019-12-27T18:11:19.117Z",
      "resolved_by": {
        "email_address": "email_address",
        "name": "name",
        "type": "user_actor",
        "user_id": "user_id"
      },
      "status": "approved",
      "type": "connector_request"
    }
  ],
  "next_page": "next_page"
}
```

## Get Connector Request

**GET** `/v1/organizations/connector_requests/{directory_connector_id}`

Retrieve the organization's Connector Request for one directory connector.

Returns `404` when no current member of the organization has asked for the connector.

**Accepted credentials:** an Admin API key with the `read:connectors` or `read:org_audit` scope, or a Compliance Access Key with the `read:compliance_org_data` scope. That scope is accepted only while the Compliance API is enabled.

Every request must include the beta header `anthropic-beta: ce-connectors-2026-09-16`. A request without it returns `404`, exactly as if the endpoint did not exist. The Connectors API is in beta and is available to Claude Enterprise organizations only. It is not available to Claude Platform (Claude Console) organizations, or to organizations with HIPAA readiness enabled.

### Path parameters

- `directory_connector_id: string`

  ID of the connector's listing in the connector directory (prefixed `mcpd_`), the same ID as `directory_connector.id` on Connector Requests and Connector Request Blocks.

### Query parameters

- `organization_id: optional string`

  For a `read:compliance_org_data` or `read:org_audit` key created for all of a parent organization's linked organizations: a child organization of that parent to read instead of the organization the key was created in, given as the organization's UUID or its `org_`-prefixed ID. A value that is neither returns a 400; an organization that is not a child of the key's parent, or where the Connectors API is not available, returns a 404. Any other key may pass only its own organization's ID here; another organization returns a 404. A key with no organization of its own must always pass `organization_id`.

### Headers

- `"anthropic-beta": array of AnthropicBeta`

  This endpoint is in beta: requests must send `ce-connectors-2026-09-16` in this header.

  - `string`

  - `"computer-use-2024-10-22"`

  - `"computer-use-2025-01-24"`

  - `"output-128k-2025-02-19"`

  - `"mcp-client-2025-04-04"`

  - `"mcp-client-2025-11-20"`

  - `"dev-full-thinking-2025-05-14"`

  - `"interleaved-thinking-2025-05-14"`

  - `"code-execution-2025-05-22"`

  - `"context-1m-2025-08-07"`

  - `"context-management-2025-06-27"`

  - `"model-context-window-exceeded-2025-08-26"`

  - `"fast-mode-2026-02-01"`

  - `"output-300k-2026-03-24"`

  - `"user-profiles-2026-03-24"`

  - `"user-profiles-2026-08-18"`

  - `"user-profiles-2026-09-04"`

  - `"advisor-tool-2026-03-01"`

  - `"managed-agents-2026-04-01"`

  - `"dreaming-2026-04-21"`

  - `"thinking-token-count-2026-05-13"`

  - `"server-side-fallback-2026-06-01"`

  - `"server-side-fallback-2026-07-01"`

  - `"fallback-credit-2026-06-01"`

  - `"fallback-credit-2026-07-01"`

  - `"agent-memory-2026-07-22"`

  - `"mid-conversation-tool-changes-2026-07-01"`

  - `"compact-2026-01-12"`

  - `"computer-use-2025-11-24"`

  - `"mcp-tunnels-2026-06-22"`

  - `"structured-outputs-2025-11-13"`

  - `"task-budgets-2026-03-13"`

  - `"thinking-display-updates-2026-08-18"`

  - `"mid-conversation-output-config-2026-07-01"`

  - `"thinking-binding-controls-2026-08-01"`

  - `"mid-conversation-system-clear-at-2026-08-21"`

  - `"compact-2026-09-04"`

  - `"inline-tools-2026-09-15"`

  - `"mcp-client-2026-09-15"`

  - `"ce-plugins-2026-09-01"`

  - `"spend-limit-reads-2026-09-26"`

  - `"telemetry-destinations-2026-08-11"`

  - `"webhooks-2026-10-07"`

  - `"admin-user-sign-out-2026-10-08"`

  - `"message-threads-2026-08-12"`

  - `"analytics-usage-cost-2026-08-24"`

  - `"experimental-claude-tag-2026-10-21"`

  - `"admin-ip-allowlist-2026-10-22"`

  - `"ce-claude-code-managed-settings-2026-10-06"`

  - `"ce-connectors-2026-09-16"`

  - `"ce-project-tags-2026-10-09"`

  - `"efs-2026-10-01"`

  - `"google-managed-data-controls-2026-09-01"`

  - `"mcp-client-2026-11-21"`

  - `"platform-efs-attestation-2026-11-05"`

  - `"resumption-2026-10-08"`

  - `"thinking-display-titles-2026-12-01"`

  - `"user-profiles-billing-2026-10-01"`

### Returns

- `BetaConnectorRequest object`

  The requests the organization's current members made for one directory connector,
  gathered into one object. It has no ID of its own and is addressed by
  `directory_connector.id`.

  - `type: "connector_request"`

    Object type. Always `connector_request`.

    default: connector_request

  - `blocked: boolean`

    Whether a Connector Request Block is set on the connector, so that members cannot ask for it.

  - `connector_id: string or null`

    ID of the organization's Connector for this listing (prefixed `mcpsrv_`), however it was added. null while the organization has none, including after it removed one.

  - `created_at: string`

    RFC 3339 datetime string: when the earliest of its current requesters asked.

    format: date-time

  - `directory_connector: BetaDirectoryConnector`

    The directory connector the members asked for.

    - `type: "directory_connector"`

      Object type. Always `directory_connector`.

      default: directory_connector

    - `id: string`

      Tagged ID of the directory listing (`mcpd_` prefix). The same for every organization; distinct from the `mcpsrv_` ID an organization's enabled connector has.

    - `description: string or null`

      The listing's one-line description; null when the listing gives none, or once delisted.

    - `directory_url: string or null`

      The listing's page in the connector directory on claude.ai; null when the listing has no page yet, or once delisted.

    - `name: string or null`

      The listing's display name as members see it; when the directory no longer lists the connector, the name it last gave it, or null.

    - `url: string or null`

      The origin (scheme://host[:port]) of the server's URL, never its path or query; null when the listing has no fixed URL (none, or one chosen at enable time), or once delisted.

  - `latest_requested_at: string`

    RFC 3339 datetime string: when a member most recently asked.

    format: date-time

  - `resolution_id: string or null`

    Identifies the decision that `status` reports (prefixed `rsln_`); the same on every requester that decision answered. null while `pending`, or when that decision was made before decisions had identifiers.

  - `resolved_at: string or null`

    RFC 3339 datetime string: when the decision that `status` reports was made; null while `pending`.

    format: date-time

  - `resolved_by: BetaConnectorRequestResolvedBy or null`

    Who made the decision that `status` reports: an `api_actor` for an Admin API key, named even after the key is deleted, or a `user_actor` for an owner in claude.ai. null while `pending`, when the deciding owner has left the organization or deleted their account, or when Anthropic enabled the connector.

    - `BetaConnectorUserActor object`

      A member of the organization, by identity only: their user ID, name and
      email address.

      - `type: "user_actor"`

        Actor type. Always `user_actor`.

        default: user_actor

      - `email_address: string or null`

        The member's email address; null if the account was deleted.

      - `name: string or null`

        The member's full name; null if not set or the account was deleted.

      - `user_id: string`

        Tagged ID of the user (`user_` prefix).

    - `BetaConnectorAPIActor object`

      The Admin API key that acted, identified by its ID.

      - `type: "api_actor"`

        Actor type. Always `api_actor`.

        default: api_actor

      - `api_key_id: string`

        Tagged ID of the API key (`apikey_` prefix).

  - `status: BetaConnectorRequestStatus`

    `pending` while any member is waiting for a decision; otherwise the most recent decision, `approved` or `denied`, whether made through this API or in claude.ai. It reports the requests, not whether the connector is enabled now.

    - `"approved"`

    - `"denied"`

    - `"pending"`

### Errors

Any method can also return the general [HTTP errors](https://platform.claude.com/docs/en/api/errors?sdk=http).

Each code below is the value of `error.details.error_code` in the response body.

- `too_many_connector_requests` (HTTP status 400)

  There are more connector requests than this endpoint can read in one call, and retrying will not help. The message says which filter, if any, narrows the call.

### Example

```bash
curl https://api.anthropic.com/v1/organizations/connector_requests/$DIRECTORY_CONNECTOR_ID \
    -H 'anthropic-version: 2026-10-21' \
    -H 'anthropic-beta: ce-connectors-2026-09-16' \
    -H "Authorization: Bearer $ANTHROPIC_API_KEY"
```

#### Response (200)

```json
{
  "blocked": true,
  "connector_id": "connector_id",
  "created_at": "2019-12-27T18:11:19.117Z",
  "directory_connector": {
    "id": "id",
    "description": "description",
    "directory_url": "directory_url",
    "name": "name",
    "type": "directory_connector",
    "url": "url"
  },
  "latest_requested_at": "2019-12-27T18:11:19.117Z",
  "resolution_id": "resolution_id",
  "resolved_at": "2019-12-27T18:11:19.117Z",
  "resolved_by": {
    "email_address": "email_address",
    "name": "name",
    "type": "user_actor",
    "user_id": "user_id"
  },
  "status": "approved",
  "type": "connector_request"
}
```

## Approve Connector Request

**POST** `/v1/organizations/connector_requests/{directory_connector_id}/approve`

Approve the organization's Connector Request for one directory connector: enable the
connector for the organization and approve every member waiting on it.

The connector is enabled exactly as when an owner enables it in claude.ai with no
options: under the listing's name and URL, without managed sign-in, and with no RBAC
Role assignment, so members whose role grants all connectors can use it at once. Every
waiting member is approved, with this key as `resolved_by` and one new `resolution_id`,
any Connector Request Block on the connector is removed, and the returned Connector
Request's `connector_id` is the enabled Connector's ID. If the organization already has
a Connector for the listing, nothing is created and the members are approved against it.

The call is accepted while the Connector Request is `pending` or `approved`. While it is
`approved` and the organization still has the Connector, the call enables nothing and
only removes any block. While it is `denied`, the call returns a `400` with error code
`connector_request_denied`, because enabling a connector with nobody waiting would
leave the status `denied`. Enable the connector in claude.ai's settings instead, or
remove any Connector Request Block and approve after a member asks again.

Some connectors cannot be enabled through this API while the organization has no
Connector for the listing, and return a `400`: one that needs input at enable time that
only claude.ai's settings can take (`connector_requires_setup`, whose `details.setup`
says which input), one the organization enabled earlier and has since removed
(`connector_previously_removed`), any connector while the organization must accept
legal terms each time it enables one (`legal_attestation_required`), and one that
cannot be enabled in claude.ai either (`connector_unavailable`). In the first three
cases an owner can enable the connector in claude.ai, which approves this request; in
the last, deny the request so that the members waiting on it are answered. Approvals
that enable a connector are also rate limited for each organization, beyond the Admin
API's request limits, and a `429` means nothing changed.

Approving is done in steps that each take effect on their own. A `503` means the call
may have stopped part of the way: a Connector it enabled stays enabled, members it
approved stay approved, and repeating the call finishes it. A `503` with error code
`block_not_removed` means that everything but removing the block was done. Repeat the
call, or delete the Connector Request Block, to finish.

**Accepted credentials:** an Admin API key with the `write:connector_requests` scope.

Every request must include the beta header `anthropic-beta: ce-connectors-2026-09-16`. A request without it returns `404`, exactly as if the endpoint did not exist. The Connectors API is in beta and is available to Claude Enterprise organizations only. It is not available to Claude Platform (Claude Console) organizations, or to organizations with HIPAA readiness enabled.

### Path parameters

- `directory_connector_id: string`

  ID of the connector's listing in the connector directory (prefixed `mcpd_`), the same ID as `directory_connector.id` on Connector Requests and Connector Request Blocks.

### Headers

- `"anthropic-beta": array of AnthropicBeta`

  This endpoint is in beta: requests must send `ce-connectors-2026-09-16` in this header.

  - `string`

  - `"computer-use-2024-10-22"`

  - `"computer-use-2025-01-24"`

  - `"output-128k-2025-02-19"`

  - `"mcp-client-2025-04-04"`

  - `"mcp-client-2025-11-20"`

  - `"dev-full-thinking-2025-05-14"`

  - `"interleaved-thinking-2025-05-14"`

  - `"code-execution-2025-05-22"`

  - `"context-1m-2025-08-07"`

  - `"context-management-2025-06-27"`

  - `"model-context-window-exceeded-2025-08-26"`

  - `"fast-mode-2026-02-01"`

  - `"output-300k-2026-03-24"`

  - `"user-profiles-2026-03-24"`

  - `"user-profiles-2026-08-18"`

  - `"user-profiles-2026-09-04"`

  - `"advisor-tool-2026-03-01"`

  - `"managed-agents-2026-04-01"`

  - `"dreaming-2026-04-21"`

  - `"thinking-token-count-2026-05-13"`

  - `"server-side-fallback-2026-06-01"`

  - `"server-side-fallback-2026-07-01"`

  - `"fallback-credit-2026-06-01"`

  - `"fallback-credit-2026-07-01"`

  - `"agent-memory-2026-07-22"`

  - `"mid-conversation-tool-changes-2026-07-01"`

  - `"compact-2026-01-12"`

  - `"computer-use-2025-11-24"`

  - `"mcp-tunnels-2026-06-22"`

  - `"structured-outputs-2025-11-13"`

  - `"task-budgets-2026-03-13"`

  - `"thinking-display-updates-2026-08-18"`

  - `"mid-conversation-output-config-2026-07-01"`

  - `"thinking-binding-controls-2026-08-01"`

  - `"mid-conversation-system-clear-at-2026-08-21"`

  - `"compact-2026-09-04"`

  - `"inline-tools-2026-09-15"`

  - `"mcp-client-2026-09-15"`

  - `"ce-plugins-2026-09-01"`

  - `"spend-limit-reads-2026-09-26"`

  - `"telemetry-destinations-2026-08-11"`

  - `"webhooks-2026-10-07"`

  - `"admin-user-sign-out-2026-10-08"`

  - `"message-threads-2026-08-12"`

  - `"analytics-usage-cost-2026-08-24"`

  - `"experimental-claude-tag-2026-10-21"`

  - `"admin-ip-allowlist-2026-10-22"`

  - `"ce-claude-code-managed-settings-2026-10-06"`

  - `"ce-connectors-2026-09-16"`

  - `"ce-project-tags-2026-10-09"`

  - `"efs-2026-10-01"`

  - `"google-managed-data-controls-2026-09-01"`

  - `"mcp-client-2026-11-21"`

  - `"platform-efs-attestation-2026-11-05"`

  - `"resumption-2026-10-08"`

  - `"thinking-display-titles-2026-12-01"`

  - `"user-profiles-billing-2026-10-01"`

### Returns

- `BetaConnectorRequest object`

  The requests the organization's current members made for one directory connector,
  gathered into one object. It has no ID of its own and is addressed by
  `directory_connector.id`.

  - `type: "connector_request"`

    Object type. Always `connector_request`.

    default: connector_request

  - `blocked: boolean`

    Whether a Connector Request Block is set on the connector, so that members cannot ask for it.

  - `connector_id: string or null`

    ID of the organization's Connector for this listing (prefixed `mcpsrv_`), however it was added. null while the organization has none, including after it removed one.

  - `created_at: string`

    RFC 3339 datetime string: when the earliest of its current requesters asked.

    format: date-time

  - `directory_connector: BetaDirectoryConnector`

    The directory connector the members asked for.

    - `type: "directory_connector"`

      Object type. Always `directory_connector`.

      default: directory_connector

    - `id: string`

      Tagged ID of the directory listing (`mcpd_` prefix). The same for every organization; distinct from the `mcpsrv_` ID an organization's enabled connector has.

    - `description: string or null`

      The listing's one-line description; null when the listing gives none, or once delisted.

    - `directory_url: string or null`

      The listing's page in the connector directory on claude.ai; null when the listing has no page yet, or once delisted.

    - `name: string or null`

      The listing's display name as members see it; when the directory no longer lists the connector, the name it last gave it, or null.

    - `url: string or null`

      The origin (scheme://host[:port]) of the server's URL, never its path or query; null when the listing has no fixed URL (none, or one chosen at enable time), or once delisted.

  - `latest_requested_at: string`

    RFC 3339 datetime string: when a member most recently asked.

    format: date-time

  - `resolution_id: string or null`

    Identifies the decision that `status` reports (prefixed `rsln_`); the same on every requester that decision answered. null while `pending`, or when that decision was made before decisions had identifiers.

  - `resolved_at: string or null`

    RFC 3339 datetime string: when the decision that `status` reports was made; null while `pending`.

    format: date-time

  - `resolved_by: BetaConnectorRequestResolvedBy or null`

    Who made the decision that `status` reports: an `api_actor` for an Admin API key, named even after the key is deleted, or a `user_actor` for an owner in claude.ai. null while `pending`, when the deciding owner has left the organization or deleted their account, or when Anthropic enabled the connector.

    - `BetaConnectorUserActor object`

      A member of the organization, by identity only: their user ID, name and
      email address.

      - `type: "user_actor"`

        Actor type. Always `user_actor`.

        default: user_actor

      - `email_address: string or null`

        The member's email address; null if the account was deleted.

      - `name: string or null`

        The member's full name; null if not set or the account was deleted.

      - `user_id: string`

        Tagged ID of the user (`user_` prefix).

    - `BetaConnectorAPIActor object`

      The Admin API key that acted, identified by its ID.

      - `type: "api_actor"`

        Actor type. Always `api_actor`.

        default: api_actor

      - `api_key_id: string`

        Tagged ID of the API key (`apikey_` prefix).

  - `status: BetaConnectorRequestStatus`

    `pending` while any member is waiting for a decision; otherwise the most recent decision, `approved` or `denied`, whether made through this API or in claude.ai. It reports the requests, not whether the connector is enabled now.

    - `"approved"`

    - `"denied"`

    - `"pending"`

### Errors

Any method can also return the general [HTTP errors](https://platform.claude.com/docs/en/api/errors?sdk=http).

Each code below is the value of `error.details.error_code` in the response body.

- `cmek_key_disabled` (HTTP status 400)

  The workspace's customer-managed encryption key is disabled or revoked. Re-enable the key, then retry.

- `connector_previously_removed` (HTTP status 400)

  The organization enabled this connector earlier and has since removed it, and only an owner in claude.ai can enable it again, which approves the Connector Request.

- `connector_request_denied` (HTTP status 400)

  The Connector Request was denied and no member is waiting on it, so it cannot be approved. Enable the connector in claude.ai's settings, or remove any Connector Request Block and approve after a member asks again.

- `connector_requires_setup` (HTTP status 400)

  Enabling the connector needs input that only claude.ai's settings can take, so it cannot be enabled through this API. An owner who enables it in claude.ai approves the Connector Request.

- `connector_unavailable` (HTTP status 400)

  The connector cannot be enabled for the organization, through this API or in claude.ai: for example, the connector directory no longer lists it or does not offer it to the organization. Deny the Connector Request so that the members waiting on it are answered.

- `legal_attestation_required` (HTTP status 400)

  The organization must accept legal terms each time it enables a connector, which only a signed-in owner can do, so the connector cannot be enabled through this API. An owner who enables it in claude.ai approves the Connector Request.

- `too_many_connector_requests` (HTTP status 400)

  There are more connector requests than this endpoint can read in one call, and retrying will not help. The message says which filter, if any, narrows the call.

- `sandbox_egress_restricted` (HTTP status 403)

  The request came from a Claude sandbox with restricted network access, which is not allowed to make this request. Send it from outside the sandbox, or from a sandbox with unrestricted network access.

- `block_not_removed` (HTTP status 503)

  The connector was enabled and the Connector Request approved, but its Connector Request Block could not be removed. Repeat the request, or delete the block, to finish.

### Example

```bash
curl https://api.anthropic.com/v1/organizations/connector_requests/$DIRECTORY_CONNECTOR_ID/approve \
    -X POST \
    -H 'Content-Length: 0' \
    -H 'anthropic-version: 2026-10-21' \
    -H 'anthropic-beta: ce-connectors-2026-09-16' \
    -H "Authorization: Bearer $ANTHROPIC_API_KEY"
```

#### Response (200)

```json
{
  "blocked": true,
  "connector_id": "connector_id",
  "created_at": "2019-12-27T18:11:19.117Z",
  "directory_connector": {
    "id": "id",
    "description": "description",
    "directory_url": "directory_url",
    "name": "name",
    "type": "directory_connector",
    "url": "url"
  },
  "latest_requested_at": "2019-12-27T18:11:19.117Z",
  "resolution_id": "resolution_id",
  "resolved_at": "2019-12-27T18:11:19.117Z",
  "resolved_by": {
    "email_address": "email_address",
    "name": "name",
    "type": "user_actor",
    "user_id": "user_id"
  },
  "status": "approved",
  "type": "connector_request"
}
```

## Deny Connector Request

**POST** `/v1/organizations/connector_requests/{directory_connector_id}/deny`

Deny the organization's Connector Request for one directory connector: every member
waiting on it is denied, and with `block` the connector is also blocked, so that
members can no longer ask for it.

The denial uses this key as `resolved_by` and one new `resolution_id`. Members are not
emailed, and claude.ai shows them the outcome. The call is also accepted as a retry
while the Connector Request is `denied`, and then sets the block if `block` is true
and no block is set yet. While the Connector Request is `approved`, the call returns a `400`
with error code `connector_request_approved`. Set a Connector Request Block instead if
members should not be able to ask for the connector again.

Denying is done in steps that each take effect on their own. A `503` means the call may
have stopped part of the way: members it denied stay denied, and repeating the call
finishes it. A `503` with error code `block_not_recorded` means that the members were
denied but the block was not recorded. Repeat the call to finish.

**Accepted credentials:** an Admin API key with the `write:connector_requests` scope.

Every request must include the beta header `anthropic-beta: ce-connectors-2026-09-16`. A request without it returns `404`, exactly as if the endpoint did not exist. The Connectors API is in beta and is available to Claude Enterprise organizations only. It is not available to Claude Platform (Claude Console) organizations, or to organizations with HIPAA readiness enabled.

### Path parameters

- `directory_connector_id: string`

  ID of the connector's listing in the connector directory (prefixed `mcpd_`), the same ID as `directory_connector.id` on Connector Requests and Connector Request Blocks.

### Headers

- `"anthropic-beta": array of AnthropicBeta`

  This endpoint is in beta: requests must send `ce-connectors-2026-09-16` in this header.

  - `string`

  - `"computer-use-2024-10-22"`

  - `"computer-use-2025-01-24"`

  - `"output-128k-2025-02-19"`

  - `"mcp-client-2025-04-04"`

  - `"mcp-client-2025-11-20"`

  - `"dev-full-thinking-2025-05-14"`

  - `"interleaved-thinking-2025-05-14"`

  - `"code-execution-2025-05-22"`

  - `"context-1m-2025-08-07"`

  - `"context-management-2025-06-27"`

  - `"model-context-window-exceeded-2025-08-26"`

  - `"fast-mode-2026-02-01"`

  - `"output-300k-2026-03-24"`

  - `"user-profiles-2026-03-24"`

  - `"user-profiles-2026-08-18"`

  - `"user-profiles-2026-09-04"`

  - `"advisor-tool-2026-03-01"`

  - `"managed-agents-2026-04-01"`

  - `"dreaming-2026-04-21"`

  - `"thinking-token-count-2026-05-13"`

  - `"server-side-fallback-2026-06-01"`

  - `"server-side-fallback-2026-07-01"`

  - `"fallback-credit-2026-06-01"`

  - `"fallback-credit-2026-07-01"`

  - `"agent-memory-2026-07-22"`

  - `"mid-conversation-tool-changes-2026-07-01"`

  - `"compact-2026-01-12"`

  - `"computer-use-2025-11-24"`

  - `"mcp-tunnels-2026-06-22"`

  - `"structured-outputs-2025-11-13"`

  - `"task-budgets-2026-03-13"`

  - `"thinking-display-updates-2026-08-18"`

  - `"mid-conversation-output-config-2026-07-01"`

  - `"thinking-binding-controls-2026-08-01"`

  - `"mid-conversation-system-clear-at-2026-08-21"`

  - `"compact-2026-09-04"`

  - `"inline-tools-2026-09-15"`

  - `"mcp-client-2026-09-15"`

  - `"ce-plugins-2026-09-01"`

  - `"spend-limit-reads-2026-09-26"`

  - `"telemetry-destinations-2026-08-11"`

  - `"webhooks-2026-10-07"`

  - `"admin-user-sign-out-2026-10-08"`

  - `"message-threads-2026-08-12"`

  - `"analytics-usage-cost-2026-08-24"`

  - `"experimental-claude-tag-2026-10-21"`

  - `"admin-ip-allowlist-2026-10-22"`

  - `"ce-claude-code-managed-settings-2026-10-06"`

  - `"ce-connectors-2026-09-16"`

  - `"ce-project-tags-2026-10-09"`

  - `"efs-2026-10-01"`

  - `"google-managed-data-controls-2026-09-01"`

  - `"mcp-client-2026-11-21"`

  - `"platform-efs-attestation-2026-11-05"`

  - `"resumption-2026-10-08"`

  - `"thinking-display-titles-2026-12-01"`

  - `"user-profiles-billing-2026-10-01"`

### Body parameters

- `block: optional boolean`

  Also set a Connector Request Block on the connector, so that members can no longer ask for it. Defaults to `false`.

### Returns

- `BetaConnectorRequest object`

  The requests the organization's current members made for one directory connector,
  gathered into one object. It has no ID of its own and is addressed by
  `directory_connector.id`.

  - `type: "connector_request"`

    Object type. Always `connector_request`.

    default: connector_request

  - `blocked: boolean`

    Whether a Connector Request Block is set on the connector, so that members cannot ask for it.

  - `connector_id: string or null`

    ID of the organization's Connector for this listing (prefixed `mcpsrv_`), however it was added. null while the organization has none, including after it removed one.

  - `created_at: string`

    RFC 3339 datetime string: when the earliest of its current requesters asked.

    format: date-time

  - `directory_connector: BetaDirectoryConnector`

    The directory connector the members asked for.

    - `type: "directory_connector"`

      Object type. Always `directory_connector`.

      default: directory_connector

    - `id: string`

      Tagged ID of the directory listing (`mcpd_` prefix). The same for every organization; distinct from the `mcpsrv_` ID an organization's enabled connector has.

    - `description: string or null`

      The listing's one-line description; null when the listing gives none, or once delisted.

    - `directory_url: string or null`

      The listing's page in the connector directory on claude.ai; null when the listing has no page yet, or once delisted.

    - `name: string or null`

      The listing's display name as members see it; when the directory no longer lists the connector, the name it last gave it, or null.

    - `url: string or null`

      The origin (scheme://host[:port]) of the server's URL, never its path or query; null when the listing has no fixed URL (none, or one chosen at enable time), or once delisted.

  - `latest_requested_at: string`

    RFC 3339 datetime string: when a member most recently asked.

    format: date-time

  - `resolution_id: string or null`

    Identifies the decision that `status` reports (prefixed `rsln_`); the same on every requester that decision answered. null while `pending`, or when that decision was made before decisions had identifiers.

  - `resolved_at: string or null`

    RFC 3339 datetime string: when the decision that `status` reports was made; null while `pending`.

    format: date-time

  - `resolved_by: BetaConnectorRequestResolvedBy or null`

    Who made the decision that `status` reports: an `api_actor` for an Admin API key, named even after the key is deleted, or a `user_actor` for an owner in claude.ai. null while `pending`, when the deciding owner has left the organization or deleted their account, or when Anthropic enabled the connector.

    - `BetaConnectorUserActor object`

      A member of the organization, by identity only: their user ID, name and
      email address.

      - `type: "user_actor"`

        Actor type. Always `user_actor`.

        default: user_actor

      - `email_address: string or null`

        The member's email address; null if the account was deleted.

      - `name: string or null`

        The member's full name; null if not set or the account was deleted.

      - `user_id: string`

        Tagged ID of the user (`user_` prefix).

    - `BetaConnectorAPIActor object`

      The Admin API key that acted, identified by its ID.

      - `type: "api_actor"`

        Actor type. Always `api_actor`.

        default: api_actor

      - `api_key_id: string`

        Tagged ID of the API key (`apikey_` prefix).

  - `status: BetaConnectorRequestStatus`

    `pending` while any member is waiting for a decision; otherwise the most recent decision, `approved` or `denied`, whether made through this API or in claude.ai. It reports the requests, not whether the connector is enabled now.

    - `"approved"`

    - `"denied"`

    - `"pending"`

### Errors

Any method can also return the general [HTTP errors](https://platform.claude.com/docs/en/api/errors?sdk=http).

Each code below is the value of `error.details.error_code` in the response body.

- `connector_request_approved` (HTTP status 400)

  The Connector Request is already approved and no member is waiting on it, so it cannot be denied. Set a Connector Request Block if members should not be able to ask for the connector again.

- `too_many_connector_requests` (HTTP status 400)

  There are more connector requests than this endpoint can read in one call, and retrying will not help. The message says which filter, if any, narrows the call.

- `sandbox_egress_restricted` (HTTP status 403)

  The request came from a Claude sandbox with restricted network access, which is not allowed to make this request. Send it from outside the sandbox, or from a sandbox with unrestricted network access.

- `block_not_recorded` (HTTP status 503)

  The members waiting on the connector were denied, but the Connector Request Block could not be recorded. Repeat the request to finish.

### Example

```bash
curl https://api.anthropic.com/v1/organizations/connector_requests/$DIRECTORY_CONNECTOR_ID/deny \
    -X POST \
    -H 'anthropic-version: 2026-10-21' \
    -H 'anthropic-beta: ce-connectors-2026-09-16' \
    -H "Authorization: Bearer $ANTHROPIC_API_KEY"
```

#### Response (200)

```json
{
  "blocked": true,
  "connector_id": "connector_id",
  "created_at": "2019-12-27T18:11:19.117Z",
  "directory_connector": {
    "id": "id",
    "description": "description",
    "directory_url": "directory_url",
    "name": "name",
    "type": "directory_connector",
    "url": "url"
  },
  "latest_requested_at": "2019-12-27T18:11:19.117Z",
  "resolution_id": "resolution_id",
  "resolved_at": "2019-12-27T18:11:19.117Z",
  "resolved_by": {
    "email_address": "email_address",
    "name": "name",
    "type": "user_actor",
    "user_id": "user_id"
  },
  "status": "approved",
  "type": "connector_request"
}
```

## Domain types

### Beta Connector Request

- `BetaConnectorRequest object`

  The requests the organization's current members made for one directory connector,
  gathered into one object. It has no ID of its own and is addressed by
  `directory_connector.id`.

  - `type: "connector_request"`

    Object type. Always `connector_request`.

    default: connector_request

  - `blocked: boolean`

    Whether a Connector Request Block is set on the connector, so that members cannot ask for it.

  - `connector_id: string or null`

    ID of the organization's Connector for this listing (prefixed `mcpsrv_`), however it was added. null while the organization has none, including after it removed one.

  - `created_at: string`

    RFC 3339 datetime string: when the earliest of its current requesters asked.

    format: date-time

  - `directory_connector: BetaDirectoryConnector`

    The directory connector the members asked for.

    - `type: "directory_connector"`

      Object type. Always `directory_connector`.

      default: directory_connector

    - `id: string`

      Tagged ID of the directory listing (`mcpd_` prefix). The same for every organization; distinct from the `mcpsrv_` ID an organization's enabled connector has.

    - `description: string or null`

      The listing's one-line description; null when the listing gives none, or once delisted.

    - `directory_url: string or null`

      The listing's page in the connector directory on claude.ai; null when the listing has no page yet, or once delisted.

    - `name: string or null`

      The listing's display name as members see it; when the directory no longer lists the connector, the name it last gave it, or null.

    - `url: string or null`

      The origin (scheme://host[:port]) of the server's URL, never its path or query; null when the listing has no fixed URL (none, or one chosen at enable time), or once delisted.

  - `latest_requested_at: string`

    RFC 3339 datetime string: when a member most recently asked.

    format: date-time

  - `resolution_id: string or null`

    Identifies the decision that `status` reports (prefixed `rsln_`); the same on every requester that decision answered. null while `pending`, or when that decision was made before decisions had identifiers.

  - `resolved_at: string or null`

    RFC 3339 datetime string: when the decision that `status` reports was made; null while `pending`.

    format: date-time

  - `resolved_by: BetaConnectorRequestResolvedBy or null`

    Who made the decision that `status` reports: an `api_actor` for an Admin API key, named even after the key is deleted, or a `user_actor` for an owner in claude.ai. null while `pending`, when the deciding owner has left the organization or deleted their account, or when Anthropic enabled the connector.

    - `BetaConnectorUserActor object`

      A member of the organization, by identity only: their user ID, name and
      email address.

      - `type: "user_actor"`

        Actor type. Always `user_actor`.

        default: user_actor

      - `email_address: string or null`

        The member's email address; null if the account was deleted.

      - `name: string or null`

        The member's full name; null if not set or the account was deleted.

      - `user_id: string`

        Tagged ID of the user (`user_` prefix).

    - `BetaConnectorAPIActor object`

      The Admin API key that acted, identified by its ID.

      - `type: "api_actor"`

        Actor type. Always `api_actor`.

        default: api_actor

      - `api_key_id: string`

        Tagged ID of the API key (`apikey_` prefix).

  - `status: BetaConnectorRequestStatus`

    `pending` while any member is waiting for a decision; otherwise the most recent decision, `approved` or `denied`, whether made through this API or in claude.ai. It reports the requests, not whether the connector is enabled now.

    - `"approved"`

    - `"denied"`

    - `"pending"`

### Beta Connector Request Approved Error Details

- `BetaConnectorRequestApprovedErrorDetails object`

  - `error_code: "connector_request_approved"`

### Beta Connector Request Denied Error Details

- `BetaConnectorRequestDeniedErrorDetails object`

  - `error_code: "connector_request_denied"`

### Beta Connector Request Resolved By

- `BetaConnectorRequestResolvedBy = BetaConnectorUserActor or BetaConnectorAPIActor`

  - `BetaConnectorUserActor object`

    A member of the organization, by identity only: their user ID, name and
    email address.

    - `type: "user_actor"`

      Actor type. Always `user_actor`.

      default: user_actor

    - `email_address: string or null`

      The member's email address; null if the account was deleted.

    - `name: string or null`

      The member's full name; null if not set or the account was deleted.

    - `user_id: string`

      Tagged ID of the user (`user_` prefix).

  - `BetaConnectorAPIActor object`

    The Admin API key that acted, identified by its ID.

    - `type: "api_actor"`

      Actor type. Always `api_actor`.

      default: api_actor

    - `api_key_id: string`

      Tagged ID of the API key (`apikey_` prefix).

### Beta Connector Request Status

- `BetaConnectorRequestStatus = "approved" or "denied" or "pending"`

  - `"approved"`

  - `"denied"`

  - `"pending"`

### Beta Too Many Connector Requests Error Details

- `BetaTooManyConnectorRequestsErrorDetails object`

  - `error_code: "too_many_connector_requests"`

## Errors

### connector_request_approved

HTTP status 400

- `error_code: "connector_request_approved"`

  The Connector Request is already approved and no member is waiting on it, so it cannot be denied. Set a Connector Request Block if members should not be able to ask for the connector again.

  - `details: BetaConnectorRequestApprovedErrorDetails`

    - `error_code: "connector_request_approved"`

### connector_request_denied

HTTP status 400

- `error_code: "connector_request_denied"`

  The Connector Request was denied and no member is waiting on it, so it cannot be approved. Enable the connector in claude.ai's settings, or remove any Connector Request Block and approve after a member asks again.

  - `details: BetaConnectorRequestDeniedErrorDetails`

    - `error_code: "connector_request_denied"`

### too_many_connector_requests

HTTP status 400

- `error_code: "too_many_connector_requests"`

  There are more connector requests than this endpoint can read in one call, and retrying will not help. The message says which filter, if any, narrows the call.

  - `details: BetaTooManyConnectorRequestsErrorDetails`

    - `error_code: "too_many_connector_requests"`

## Connector Requests › Requesters

### List Connector Request Requesters

**GET** `/v1/organizations/connector_requests/{directory_connector_id}/requesters`

List the members who asked for one directory connector, one entry per request, newest
first.

A member who asked again after a decision has one entry per request, and only current
members' requests are listed. The entries that one decision answered share its
`resolution_id`, so filter by `resolution_ids[]` to list the members one decision
answered. Returns `404` when no current member of the organization has asked for the
connector.

**Accepted credentials:** an Admin API key with the `read:connectors` or `read:org_audit` scope, or a Compliance Access Key with the `read:compliance_org_data` scope. That scope is accepted only while the Compliance API is enabled.

Every request must include the beta header `anthropic-beta: ce-connectors-2026-09-16`. A request without it returns `404`, exactly as if the endpoint did not exist. The Connectors API is in beta and is available to Claude Enterprise organizations only. It is not available to Claude Platform (Claude Console) organizations, or to organizations with HIPAA readiness enabled.

#### Path parameters

- `directory_connector_id: string`

  ID of the connector's listing in the connector directory (prefixed `mcpd_`), the same ID as `directory_connector.id` on Connector Requests and Connector Request Blocks.

#### Query parameters

- `"actor_ids[]": optional array of string`

  Only these members' requests (user IDs, prefixed `user_`); at most 100.

- `limit: optional number`

  Page size; default 20, max 100.

  default: 20, minimum: 1, maximum: 100

- `organization_id: optional string`

  For a `read:compliance_org_data` or `read:org_audit` key created for all of a parent organization's linked organizations: a child organization of that parent to read instead of the organization the key was created in, given as the organization's UUID or its `org_`-prefixed ID. A value that is neither returns a 400; an organization that is not a child of the key's parent, or where the Connectors API is not available, returns a 404. Any other key may pass only its own organization's ID here; another organization returns a 404. A key with no organization of its own must always pass `organization_id`.

- `page: optional string`

  Opaque cursor from a previous response's `next_page`.

- `"resolution_ids[]": optional array of string`

  Only the requests these decisions answered (`resolution_id` values, prefixed `rsln_`); at most 100.

- `"status[]": optional array of BetaConnectorRequestStatus`

  Only requests with these statuses. Omit for all.

  - `"approved"`

  - `"denied"`

  - `"pending"`

#### Headers

- `"anthropic-beta": array of AnthropicBeta`

  This endpoint is in beta: requests must send `ce-connectors-2026-09-16` in this header.

  - `string`

  - `"computer-use-2024-10-22"`

  - `"computer-use-2025-01-24"`

  - `"output-128k-2025-02-19"`

  - `"mcp-client-2025-04-04"`

  - `"mcp-client-2025-11-20"`

  - `"dev-full-thinking-2025-05-14"`

  - `"interleaved-thinking-2025-05-14"`

  - `"code-execution-2025-05-22"`

  - `"context-1m-2025-08-07"`

  - `"context-management-2025-06-27"`

  - `"model-context-window-exceeded-2025-08-26"`

  - `"fast-mode-2026-02-01"`

  - `"output-300k-2026-03-24"`

  - `"user-profiles-2026-03-24"`

  - `"user-profiles-2026-08-18"`

  - `"user-profiles-2026-09-04"`

  - `"advisor-tool-2026-03-01"`

  - `"managed-agents-2026-04-01"`

  - `"dreaming-2026-04-21"`

  - `"thinking-token-count-2026-05-13"`

  - `"server-side-fallback-2026-06-01"`

  - `"server-side-fallback-2026-07-01"`

  - `"fallback-credit-2026-06-01"`

  - `"fallback-credit-2026-07-01"`

  - `"agent-memory-2026-07-22"`

  - `"mid-conversation-tool-changes-2026-07-01"`

  - `"compact-2026-01-12"`

  - `"computer-use-2025-11-24"`

  - `"mcp-tunnels-2026-06-22"`

  - `"structured-outputs-2025-11-13"`

  - `"task-budgets-2026-03-13"`

  - `"thinking-display-updates-2026-08-18"`

  - `"mid-conversation-output-config-2026-07-01"`

  - `"thinking-binding-controls-2026-08-01"`

  - `"mid-conversation-system-clear-at-2026-08-21"`

  - `"compact-2026-09-04"`

  - `"inline-tools-2026-09-15"`

  - `"mcp-client-2026-09-15"`

  - `"ce-plugins-2026-09-01"`

  - `"spend-limit-reads-2026-09-26"`

  - `"telemetry-destinations-2026-08-11"`

  - `"webhooks-2026-10-07"`

  - `"admin-user-sign-out-2026-10-08"`

  - `"message-threads-2026-08-12"`

  - `"analytics-usage-cost-2026-08-24"`

  - `"experimental-claude-tag-2026-10-21"`

  - `"admin-ip-allowlist-2026-10-22"`

  - `"ce-claude-code-managed-settings-2026-10-06"`

  - `"ce-connectors-2026-09-16"`

  - `"ce-project-tags-2026-10-09"`

  - `"efs-2026-10-01"`

  - `"google-managed-data-controls-2026-09-01"`

  - `"mcp-client-2026-11-21"`

  - `"platform-efs-attestation-2026-11-05"`

  - `"resumption-2026-10-08"`

  - `"thinking-display-titles-2026-12-01"`

  - `"user-profiles-billing-2026-10-01"`

#### Returns

- `data: array of BetaConnectorRequestRequester`

  - `type: "connector_request_requester"`

    Object type. Always `connector_request_requester`.

    default: connector_request_requester

  - `actor: BetaConnectorUserActor or BetaConnectorAPIActor`

    The member who asked, as a `user_actor`.

    - `BetaConnectorUserActor object`

      A member of the organization, by identity only: their user ID, name and
      email address.

      - `type: "user_actor"`

        Actor type. Always `user_actor`.

        default: user_actor

      - `email_address: string or null`

        The member's email address; null if the account was deleted.

      - `name: string or null`

        The member's full name; null if not set or the account was deleted.

      - `user_id: string`

        Tagged ID of the user (`user_` prefix).

    - `BetaConnectorAPIActor object`

      The Admin API key that acted, identified by its ID.

      - `type: "api_actor"`

        Actor type. Always `api_actor`.

        default: api_actor

      - `api_key_id: string`

        Tagged ID of the API key (`apikey_` prefix).

  - `created_at: string`

    RFC 3339 datetime string: when the member asked.

    format: date-time

  - `directory_connector_id: string`

    The Connector Request this entry belongs to: the directory connector's ID (prefixed `mcpd_`).

  - `resolution_id: string or null`

    Identifies the decision that answered this request (prefixed `rsln_`), as on a Connector Request's `resolution_id`, and null in the same cases.

  - `resolved_at: string or null`

    RFC 3339 datetime string: when this request was decided; null while `pending`.

    format: date-time

  - `resolved_by: BetaConnectorRequestResolvedBy or null`

    Who decided this request, as on a Connector Request's `resolved_by`, and null in the same cases.

    - `BetaConnectorUserActor object`

      A member of the organization, by identity only: their user ID, name and
      email address.

    - `BetaConnectorAPIActor object`

      The Admin API key that acted, identified by its ID.

  - `status: BetaConnectorRequestStatus`

    `pending` until this request is decided, then `approved` or `denied`.

    - `"approved"`

    - `"denied"`

    - `"pending"`

- `next_page: string or null`

  Token to provide in as `page` in the subsequent request to retrieve the next page of data.

#### Errors

Any method can also return the general [HTTP errors](https://platform.claude.com/docs/en/api/errors?sdk=http).

Each code below is the value of `error.details.error_code` in the response body.

- `too_many_connector_requests` (HTTP status 400)

  There are more connector requests than this endpoint can read in one call, and retrying will not help. The message says which filter, if any, narrows the call.

#### Example

```bash
curl https://api.anthropic.com/v1/organizations/connector_requests/$DIRECTORY_CONNECTOR_ID/requesters \
    -H 'anthropic-version: 2026-10-21' \
    -H 'anthropic-beta: ce-connectors-2026-09-16' \
    -H "Authorization: Bearer $ANTHROPIC_API_KEY"
```

##### Response (200)

```json
{
  "data": [
    {
      "actor": {
        "email_address": "email_address",
        "name": "name",
        "type": "user_actor",
        "user_id": "user_id"
      },
      "created_at": "2019-12-27T18:11:19.117Z",
      "directory_connector_id": "directory_connector_id",
      "resolution_id": "resolution_id",
      "resolved_at": "2019-12-27T18:11:19.117Z",
      "resolved_by": {
        "email_address": "email_address",
        "name": "name",
        "type": "user_actor",
        "user_id": "user_id"
      },
      "status": "approved",
      "type": "connector_request_requester"
    }
  ],
  "next_page": "next_page"
}
```