---
title: Connectors
url: https://platform.claude.com/docs/en/api/beta/organization/analytics/connectors
---

# Connectors

## Get Connector Usage

**GET** `/v1/organizations/analytics/connectors`

Get per-connector usage for a given day, with cursor-based pagination.

Returns connector usage metrics for the organization, sorted by connector
name. Connector names are normalized from their various sources — for
example, "Atlassian MCP server" and "mcp-atlassian" both appear as
"atlassian". Use `group_by[]` to break usage out per member, per RBAC
group, or per product surface, and `filter[]` to scope results; the
parameter descriptions list the supported dimensions. Available to
organizations on a Claude Enterprise plan. Requires an API key with the
`read:analytics` scope.

### Query parameters

- `date: optional string`

  UTC date in YYYY-MM-DD format. The day to get connector usage for. Data is typically available with a 1-day lag (varies by query; the error for a too-recent date names the latest available day) and may be revised by a few percent over the following days. No earlier than 2026-01-01.

  format: date

- `ending_date: optional string`

  UTC date in YYYY-MM-DD format. End of the date range (exclusive); only valid with `starting_date`. Data is typically available with a 1-day lag (varies by query; the error for a too-recent date names the latest available day), so this can be at most today — which is also the default when omitted, resolved once when the first page is served and reused for the rest of the pagination sequence. At most 366 days after `starting_date`.

  format: date

- `"filter[]": optional array of string`

  Filters as `dimension:value`, e.g. `filter[]=rbac_group_id:{id}`. Repeat the param for OR within a dimension and across dimensions for AND. Supported dimensions on this endpoint: `connector_name`, `product`, `rbac_group_id`, `user_id`. Value forms: `connector_name` matches case-insensitively, a display name such as 'GitHub MCP' also matches its normalized stored form ('github'), and for rows whose `connector_name` is an opaque connector id the connector's display name (`connector_display_name`) also matches; `product` is one of `chat_cowork_unified`, `chat`, `claude_code`, `cowork`, or `office_agent`; `rbac_group_id` takes the tagged id (`rbac_group_...`, as emitted in responses and by the spend-limits API) or a bare group UUID, and matches users who held the group at any point during each covered UTC day (time-of-usage attribution); `user_id` takes a tagged user id (`user_...`), as emitted in responses. An unsupported dimension returns 400. At most 100 entries. `chat_cowork_unified` is accepted as a `product` value only where Chat and Cowork unified is available.

  maxItems: 100

- `"group_by[]": optional array of BetaAnalyticsConnectorGroupBy`

  Dimensions to break results out by (e.g. `group_by[]=user_id`). Supported on this endpoint: `product`, `rbac_group_id`, `user_id`. Grouped rows carry the requested dimension values as additional fields and paginate like ungrouped responses via `next_page`; an unsupported dimension returns 400. `rbac_group_id` attributes a user to every group they held at any point during each covered UTC day, so grouped rows are not an exclusive partition and can sum above org-level totals. At most 100 entries.

  maxItems: 100

  - `"product"`

  - `"rbac_group_id"`

  - `"user_id"`

- `limit: optional number`

  Number of results per page (1-1000, default 100).

  minimum: 1, maximum: 1000

- `order: optional BetaAnalyticsOrder`

  Sort direction: `asc` or `desc`. Defaults to `asc` for the endpoint's sort column and to `desc` when `order_by` names a metric (a top-N ranking). Applies to `order_by`, or to the endpoint's default sort field when `order_by` is omitted.

  - `"asc"`

  - `"desc"`

- `order_by: optional string`

  Sort field. Supported on this endpoint: `connector_name`, `distinct_user_count`, `read_call_count`, `unclassified_call_count`, `write_call_count`. An unsupported value returns 400. The default is `connector_name`. Sending it, or `order` without `order_by`, returns 400 if the request also has `group_by[]` or a filter on `product`, `rbac_group_id`, or `user_id`. `read_call_count`, `write_call_count`, and `unclassified_call_count` return 400 when the requested dates include a day before 2026-05-29.

- `page: optional string`

  Opaque cursor from a previous response's `next_page` field.

- `starting_date: optional string`

  UTC date in YYYY-MM-DD format. Start of a date range (inclusive). Enables rollup mode: one row per entity aggregated over the whole range — addable counters are summed across days, and a distinct count is never summed where summing could double-count (a field's range value is recomputed exactly over the window, approximate with typical error under 2%, null, or — for the creation-event counts, whose per-day values cannot overlap — a per-day sum that is itself exact; each field's own description says which). Use either `date` or `starting_date`, not both. Data is typically available with a 1-day lag (varies by query; the error for a too-recent date names the latest available day) and may be revised by a few percent over the following days. No earlier than 2026-01-01.

  format: date

### Headers

- `"anthropic-version": optional string`

  The version of the Claude API you want to use.

  Read more about versioning and our version history [here](https://platform.claude.com/docs/en/api/versioning?sdk=http).

### Returns

- `data: array of BetaAnalyticsConnectorActivity`

  - `chat_metrics: BetaAnalyticsConnectorChatMetrics`

    Claude.ai activity metrics for a single connector on a given day.

    - `distinct_conversation_connector_used_count: number or null`

      Number of distinct conversations in which the connector was used. Approximate (typical error <2%) in date-range mode. Null on aggregated rows where a distinct count cannot be computed.

  - `claude_code_metrics: BetaAnalyticsConnectorClaudeCodeMetrics`

    Claude Code activity metrics for a single connector on a given day.

    - `distinct_session_connector_used_count: number or null`

      Number of distinct Claude Code sessions in which the connector was used. Approximate (typical error <2%) in date-range mode. Null on aggregated rows where a distinct count cannot be computed.

  - `connector_display_name: string or null`

    Human-readable display name for rows whose `connector_name` is an opaque connector id rather than a readable name, resolved at request time from the organization's connectors (including connectors that have since been removed). `connector_name` remains the row's stable key for sorting and pagination, and `filter[]=connector_name:{value}` also matches these rows by display name. Display names are not unique, and the same connector's claude.ai usage can appear under a separate row with a readable `connector_name`. Null when `connector_name` is already a readable name, when the id cannot be resolved to one of the organization's connectors, or when display-name resolution is not enabled for this organization.

  - `connector_name: string`

    Name of the connector. Some rows carry an opaque connector id here instead of a readable name; `connector_display_name` holds the resolved name for those rows.

  - `cowork_metrics: BetaAnalyticsConnectorCoworkMetrics`

    Cowork activity metrics for a single connector on a given day.

    - `distinct_session_connector_used_count: number or null`

      Number of distinct Cowork sessions in which the connector was used. Approximate (typical error <2%) in date-range mode. Null on aggregated rows where a distinct count cannot be computed.

  - `distinct_user_count: number`

    Number of distinct users who used the connector on the requested day, or, in date-range mode, over the requested window — recomputed as an exact distinct count over the window, never a sum of per-day values.

  - `individual_auth_distinct_user_count: number or null`

    Number of distinct users whose use of this connector on the requested day ran on their own individual credential, connected through their own consent flow. Companion bucket to `managed_auth_distinct_user_count`, which carries the measurement, attribution, and null rules. Users whose requests used no stored credential count in neither bucket.

  - `managed_auth_distinct_user_count: number or null`

    Number of distinct users whose use of this connector on the requested day ran on Enterprise Managed Auth (an organization-managed credential provisioned through the organization's identity provider), read from the token record each request used. Null, never 0, when managed-auth reporting is not enabled for the organization, the value cannot be attributed to the row, no credentialed requests and no managed-token mint events (a managed credential being provisioned for a user's use of the connector) were observed that day, or the day predates 2026-07-01, the first day the backing data exists (forward-only data, no backfill). When credentialed requests or mint events were observed and attributed, both managed-auth fields populate, reporting 0 for a bucket with no users; the two counts are independent, not a partition — a user whose requests that day used both kinds of credential counts in both. Mint events carry user but not surface attribution, so they count as observed auth activity on `user_id` and `rbac_group_id` cuts — attributed to the user the credential was provisioned for — but never on a cut that references `product` (group or filter). Date-range rollup mode (`starting_date`/`ending_date`) computes both fields exactly over the window — distinct users with at least one qualifying day — when the whole window starts on or after 2026-07-01, with the null-versus-0 and mint-event rules applying with the window in place of the day; a range starting earlier reports every managed-auth field as null, never a partial-window value.

  - `office_metrics: BetaAnalyticsConnectorOfficeMetrics`

    Office Agent activity metrics for a single connector on a given day, broken out by Office product.

    - `excel: BetaAnalyticsConnectorOfficeProductMetrics`

      Office Agent activity metrics for a single connector on a given day within one Office product.

      - `distinct_session_connector_used_count: number or null`

        Number of distinct Office Agent sessions in which the connector was used. Approximate (typical error <2%) in date-range mode. Null on aggregated rows where a distinct count cannot be computed.

    - `outlook: BetaAnalyticsConnectorOfficeProductMetrics`

      Office Agent activity metrics for a single connector on a given day within one Office product.

    - `powerpoint: BetaAnalyticsConnectorOfficeProductMetrics`

      Office Agent activity metrics for a single connector on a given day within one Office product.

    - `word: BetaAnalyticsConnectorOfficeProductMetrics`

      Office Agent activity metrics for a single connector on a given day within one Office product.

  - `read_call_count: number or null`

    Number of connector tool calls on the requested day whose trusted read-only annotation marked them read-only. Call count, not distinct users. Every call recorded on a classified surface lands in exactly one of `read_call_count`, `write_call_count`, or `unclassified_call_count`, so the three sum to the day's classified calls. Classification is forward-only per surface: claude.ai from 2026-06-01, Claude Code from 2026-05-30, Claude in Office from 2026-05-29, Cowork from 2026-06-02 (Cowork clients predating annotation forwarding land in `unclassified_call_count`). Null, never 0, when the value cannot be stated: the read/write split is not enabled for this organization, or the day predates 2026-05-29. For a date-range total, sum the per-day values, but treat a window that extends before 2026-05-29 as null rather than summing only its covered days — date-range rollup mode (`starting_date`/`ending_date`) applies both rules server-side.

  - `unclassified_call_count: number or null`

    Number of connector tool calls on the requested day with no trusted read-only annotation — the annotation is optional in the MCP spec and is discarded when connector access controls are active, so unclassified calls are common. This field shows how much of the day's classified activity the read/write split actually covers. Call count, not distinct users. One of the three call-classification buckets; see `read_call_count` for the per-surface data-start dates, null conditions, and date-range guidance.

  - `write_call_count: number or null`

    Number of connector tool calls on the requested day whose trusted read-only annotation marked them not read-only. Call count, not distinct users. One of the three call-classification buckets; see `read_call_count` for the per-surface data-start dates, null conditions, and date-range guidance.

  - `chat_cowork_unified_metrics: optional BetaAnalyticsConnectorChatCoworkUnifiedMetrics or null`

    Connector use recorded while members had Chat and Cowork unified (Cowork's features inside claude.ai chat) turned on, split into chat conversations and Cowork sessions. A count is null in date-range mode where it cannot be computed. Omitted from the response where Chat and Cowork unified is not available.

    - `chat: BetaAnalyticsConnectorChatCoworkUnifiedChatMetrics`

      A connector's use in chat conversations recorded while members had
      Chat and Cowork unified turned on.

      - `distinct_conversation_connector_used_count: number or null`

        Same measure as `chat_metrics.distinct_conversation_connector_used_count`, for activity recorded while members had Chat and Cowork unified turned on. Approximate (typical error <2%) in date-range mode. Null on aggregated rows where a distinct count cannot be computed.

    - `sessions: BetaAnalyticsConnectorChatCoworkUnifiedSessionsMetrics`

      A connector's use in Cowork sessions recorded while members had
      Chat and Cowork unified turned on.

      - `distinct_session_connector_used_count: number or null`

        Same measure as `cowork_metrics.distinct_session_connector_used_count`, for activity recorded while members had Chat and Cowork unified turned on. Approximate (typical error <2%) in date-range mode. Null on aggregated rows where a distinct count cannot be computed.

  - `product: optional string or null`

    Product that produced this row's activity: one of `chat`, `claude_code`, `cowork`, `office_agent`, or `chat_cowork_unified` (Chat and Cowork unified). These are the canonical Cost & Usage product names; an `office_agent` row's per-surface breakdown is in its `office_metrics`. On `/plugins` only `cowork`, `claude_code` and `chat_cowork_unified` occur (the only surfaces with plugin attribution); on `/artifacts` only `chat`, `claude_code`, `cowork` and `chat_cowork_unified` occur (the surfaces that create artifacts); `/apps/chat/projects` does not support the product dimension (a `product` entry in `group_by[]` or `filter[]` there is rejected). Present only when the request grouped by `product`.

  - `rbac_group_id: optional string or null`

    Tagged RBAC group identifier (`rbac_group_...`), matching the spend-limits API spelling. Present only when the request grouped by `rbac_group_id`.

  - `rbac_group_name: optional string or null`

    Resolved RBAC group display name, alongside `rbac_group_id` when name resolution is available. Null if the group has been deleted or its name could not be resolved; `rbac_group_id` remains the stable key.

  - `user_id: optional string or null`

    Tagged user identifier (e.g. `user_...`). Present only when the request grouped by `user_id`.

- `next_page: string or null`

  Opaque cursor for the next page, or null if no more results

### Example

```bash
curl https://api.anthropic.com/v1/organizations/analytics/connectors \
    -H 'anthropic-version: 2026-10-21' \
    -H "Authorization: Bearer $ANTHROPIC_API_KEY"
```

#### Response (200)

```json
{
  "data": [
    {
      "chat_metrics": {
        "distinct_conversation_connector_used_count": 0
      },
      "claude_code_metrics": {
        "distinct_session_connector_used_count": 0
      },
      "connector_display_name": "connector_display_name",
      "connector_name": "connector_name",
      "cowork_metrics": {
        "distinct_session_connector_used_count": 0
      },
      "distinct_user_count": 0,
      "individual_auth_distinct_user_count": 0,
      "managed_auth_distinct_user_count": 0,
      "office_metrics": {
        "excel": {
          "distinct_session_connector_used_count": 0
        },
        "outlook": {
          "distinct_session_connector_used_count": 0
        },
        "powerpoint": {
          "distinct_session_connector_used_count": 0
        },
        "word": {
          "distinct_session_connector_used_count": 0
        }
      },
      "read_call_count": 0,
      "unclassified_call_count": 0,
      "write_call_count": 0,
      "chat_cowork_unified_metrics": {
        "chat": {
          "distinct_conversation_connector_used_count": 0
        },
        "sessions": {
          "distinct_session_connector_used_count": 0
        }
      },
      "product": "product",
      "rbac_group_id": "rbac_group_id",
      "rbac_group_name": "rbac_group_name",
      "user_id": "user_id"
    }
  ],
  "next_page": "next_page"
}
```