---
title: Connectors
url: https://platform.claude.com/docs/en/api/beta/organization/connectors
---

# Connectors

## List Connectors

**GET** `/v1/organizations/connectors`

List the organization's Connectors, the most recently added first.

A Connector is a remote MCP server the organization has added for its members: from
the connector directory in claude.ai, as a custom connector by URL, by approving a
Connector Request, or added by Anthropic (see `created_by`). A removed connector is not
listed. `enabled` is the owner's on/off switch, and `tool_policies` are the most the
owner lets members allow for each tool, with `*` as the connector-wide default. What
each RBAC Role grants for a connector is on the List Connector RBAC Roles endpoint.

**Accepted credentials:** an Admin API key with the `read:connectors` or `read:org_audit` scope, or a Compliance Access Key with the `read:compliance_org_data` scope. That scope is accepted only while the Compliance API is enabled.

Every request must include the beta header `anthropic-beta: ce-connectors-2026-09-16`. A request without it returns `404`, exactly as if the endpoint did not exist. The Connectors API is in beta and is available to Claude Enterprise organizations only. It is not available to Claude Platform (Claude Console) organizations, or to organizations with HIPAA readiness enabled.

### Query parameters

- `"created_at[gt]": optional string`

  RFC 3339 timestamp bound; combine [gte], [gt], [lte], [lt].

  format: date-time

- `"created_at[gte]": optional string`

  RFC 3339 timestamp bound; combine [gte], [gt], [lte], [lt].

  format: date-time

- `"created_at[lt]": optional string`

  RFC 3339 timestamp bound; combine [gte], [gt], [lte], [lt].

  format: date-time

- `"created_at[lte]": optional string`

  RFC 3339 timestamp bound; combine [gte], [gt], [lte], [lt].

  format: date-time

- `"directory_connector_ids[]": optional array of string`

  Only connectors added from these directory listings (prefixed `mcpd_`); at most 100.

- `enabled: optional boolean`

  Only connectors whose `enabled` switch has this value.

- `installation_source: optional "custom" or "directory"`

  Only connectors added this way: `directory` or `custom`.

  - `"custom"`

  - `"directory"`

- `limit: optional number`

  Page size; default 20, max 100.

  default: 20, minimum: 1, maximum: 100

- `organization_id: optional string`

  For a `read:compliance_org_data` or `read:org_audit` key created for all of a parent organization's linked organizations: a child organization of that parent to read instead of the organization the key was created in, given as the organization's UUID or its `org_`-prefixed ID. A value that is neither returns a 400; an organization that is not a child of the key's parent, or where the Connectors API is not available, returns a 404. Any other key may pass only its own organization's ID here; another organization returns a 404. A key with no organization of its own must always pass `organization_id`.

- `page: optional string`

  Opaque cursor from a previous response's `next_page`.

### Headers

- `"anthropic-beta": array of AnthropicBeta`

  This endpoint is in beta: requests must send `ce-connectors-2026-09-16` in this header.

  - `string`

  - `"computer-use-2024-10-22"`

  - `"computer-use-2025-01-24"`

  - `"output-128k-2025-02-19"`

  - `"mcp-client-2025-04-04"`

  - `"mcp-client-2025-11-20"`

  - `"dev-full-thinking-2025-05-14"`

  - `"interleaved-thinking-2025-05-14"`

  - `"code-execution-2025-05-22"`

  - `"context-1m-2025-08-07"`

  - `"context-management-2025-06-27"`

  - `"model-context-window-exceeded-2025-08-26"`

  - `"fast-mode-2026-02-01"`

  - `"output-300k-2026-03-24"`

  - `"user-profiles-2026-03-24"`

  - `"user-profiles-2026-08-18"`

  - `"user-profiles-2026-09-04"`

  - `"advisor-tool-2026-03-01"`

  - `"managed-agents-2026-04-01"`

  - `"dreaming-2026-04-21"`

  - `"thinking-token-count-2026-05-13"`

  - `"server-side-fallback-2026-06-01"`

  - `"server-side-fallback-2026-07-01"`

  - `"fallback-credit-2026-06-01"`

  - `"fallback-credit-2026-07-01"`

  - `"agent-memory-2026-07-22"`

  - `"mid-conversation-tool-changes-2026-07-01"`

  - `"compact-2026-01-12"`

  - `"computer-use-2025-11-24"`

  - `"mcp-tunnels-2026-06-22"`

  - `"structured-outputs-2025-11-13"`

  - `"task-budgets-2026-03-13"`

  - `"thinking-display-updates-2026-08-18"`

  - `"mid-conversation-output-config-2026-07-01"`

  - `"thinking-binding-controls-2026-08-01"`

  - `"mid-conversation-system-clear-at-2026-08-21"`

  - `"compact-2026-09-04"`

  - `"inline-tools-2026-09-15"`

  - `"mcp-client-2026-09-15"`

  - `"ce-plugins-2026-09-01"`

  - `"spend-limit-reads-2026-09-26"`

  - `"telemetry-destinations-2026-08-11"`

  - `"webhooks-2026-10-07"`

  - `"admin-user-sign-out-2026-10-08"`

  - `"message-threads-2026-08-12"`

  - `"analytics-usage-cost-2026-08-24"`

  - `"experimental-claude-tag-2026-10-21"`

  - `"admin-ip-allowlist-2026-10-22"`

  - `"ce-claude-code-managed-settings-2026-10-06"`

  - `"ce-connectors-2026-09-16"`

  - `"ce-project-tags-2026-10-09"`

  - `"efs-2026-10-01"`

  - `"google-managed-data-controls-2026-09-01"`

  - `"mcp-client-2026-11-21"`

  - `"platform-efs-attestation-2026-11-05"`

  - `"resumption-2026-10-08"`

  - `"thinking-display-titles-2026-12-01"`

  - `"user-profiles-billing-2026-10-01"`

### Returns

- `data: array of BetaConnector`

  - `type: "connector"`

    Object type. Always `connector`.

    default: connector

  - `id: string`

    Tagged ID of the connector (`mcpsrv_` prefix).

  - `created_at: string`

    RFC 3339 datetime string: when the organization added the connector.

    format: date-time

  - `created_by: BetaConnectorUserActor or BetaConnectorAPIActor or BetaConnectorSystemActor or null`

    Who added the connector: a `user_actor` for a member, an `api_actor` for an Admin API key, or a `system_actor` for an automated Anthropic process (see its `service`). null when this is not known: a connector at the URL of one of the default connectors Anthropic adds to organizations, added before 2026-07-01 UTC, when either Anthropic or a member may have added it; or, rarely, one added by an account that no longer exists. A `user_actor`'s `name` and `email_address` are null once the person has left the organization or deleted their account.

    - `BetaConnectorUserActor object`

      A member of the organization, by identity only: their user ID, name and
      email address.

      - `type: "user_actor"`

        Actor type. Always `user_actor`.

        default: user_actor

      - `email_address: string or null`

        The member's email address; null if the account was deleted.

      - `name: string or null`

        The member's full name; null if not set or the account was deleted.

      - `user_id: string`

        Tagged ID of the user (`user_` prefix).

    - `BetaConnectorAPIActor object`

      The Admin API key that acted, identified by its ID.

      - `type: "api_actor"`

        Actor type. Always `api_actor`.

        default: api_actor

      - `api_key_id: string`

        Tagged ID of the API key (`apikey_` prefix).

    - `BetaConnectorSystemActor object`

      An automated Anthropic process, acting without a member or an API key.

      - `type: "system_actor"`

        Actor type. Always `system_actor`.

        default: system_actor

      - `service: string or null`

        Which Anthropic process acted: `default-connectors`, which adds an organization's default connectors, or `connector-migration`, which turned the organization's earlier Google integrations (Gmail, Google Calendar, Google Drive) into connectors. Always set on a Connector.

  - `directory_connector: BetaDirectoryConnector or null`

    The directory listing the connector was added from; null for a custom connector.

    - `type: "directory_connector"`

      Object type. Always `directory_connector`.

      default: directory_connector

    - `id: string`

      Tagged ID of the directory listing (`mcpd_` prefix). The same for every organization; distinct from the `mcpsrv_` ID an organization's enabled connector has.

    - `description: string or null`

      The listing's one-line description; null when the listing gives none, or once delisted.

    - `directory_url: string or null`

      The listing's page in the connector directory on claude.ai; null when the listing has no page yet, or once delisted.

    - `name: string or null`

      The listing's display name as members see it; when the directory no longer lists the connector, the name it last gave it, or null.

    - `url: string or null`

      The origin (scheme://host[:port]) of the server's URL, never its path or query; null when the listing has no fixed URL (none, or one chosen at enable time), or once delisted.

  - `enabled: boolean`

    The owner's on/off switch: false exactly when `tool_policies` has a `*` entry of `blocked`.

  - `installation_source: "custom" or "directory"`

    `directory` when added from a directory listing, otherwise `custom`.

    - `"custom"`

    - `"directory"`

  - `managed_auth: boolean`

    Whether managed sign-in through the organization's identity provider is on.

  - `name: string or null`

    Display name; null when it cannot currently be read.

  - `tool_policies: array of BetaConnectorToolPolicy`

    The most the owner lets members allow for each tool. A tool without an entry is unrestricted; `*` comes first, then entries by `tool_name`, each name once.

    - `max_permission: "allow" or "ask" or "blocked"`

      The most a member may choose for the tool: `allow` (Claude calls it without asking), `ask` (the member approves each call) or `blocked` (the tool cannot be used).

      - `"allow"`

      - `"ask"`

      - `"blocked"`

    - `tool_name: string`

      The tool's name, or `*` for the connector-wide default.

  - `updated_at: string`

    RFC 3339 datetime string: when the connector's name, URL or other settings last changed. Setting a tool restriction alone does not change it.

    format: date-time

  - `updated_by: BetaConnectorUserActor or BetaConnectorAPIActor or null`

    Who last changed the connector's own settings; null until someone has, or when the last change was Anthropic's. A `user_actor`'s `name` and `email_address` follow the same rule as on `created_by`.

    - `BetaConnectorUserActor object`

      A member of the organization, by identity only: their user ID, name and
      email address.

    - `BetaConnectorAPIActor object`

      The Admin API key that acted, identified by its ID.

  - `url: string or null`

    The origin (scheme://host[:port]) of the connector's URL, never its path or query; null when the stored URL has no publishable origin.

- `next_page: string or null`

  Token to provide in as `page` in the subsequent request to retrieve the next page of data.

### Errors

Any method can also return the general [HTTP errors](https://platform.claude.com/docs/en/api/errors?sdk=http).

Each code below is the value of `error.details.error_code` in the response body.

- `too_many_connectors` (HTTP status 400)

  The organization has more connectors than this endpoint can list or, with the `enabled` filter, more connector tool restrictions than it can filter by, and retrying will not help. The message says whether listing without `enabled` will.

### Example

```bash
curl https://api.anthropic.com/v1/organizations/connectors \
    -H 'anthropic-version: 2026-10-21' \
    -H 'anthropic-beta: ce-connectors-2026-09-16' \
    -H "Authorization: Bearer $ANTHROPIC_API_KEY"
```

#### Response (200)

```json
{
  "data": [
    {
      "id": "id",
      "created_at": "2019-12-27T18:11:19.117Z",
      "created_by": {
        "email_address": "email_address",
        "name": "name",
        "type": "user_actor",
        "user_id": "user_id"
      },
      "directory_connector": {
        "id": "id",
        "description": "description",
        "directory_url": "directory_url",
        "name": "name",
        "type": "directory_connector",
        "url": "url"
      },
      "enabled": true,
      "installation_source": "custom",
      "managed_auth": true,
      "name": "name",
      "tool_policies": [
        {
          "max_permission": "allow",
          "tool_name": "tool_name"
        }
      ],
      "type": "connector",
      "updated_at": "2019-12-27T18:11:19.117Z",
      "updated_by": {
        "email_address": "email_address",
        "name": "name",
        "type": "user_actor",
        "user_id": "user_id"
      },
      "url": "url"
    }
  ],
  "next_page": "next_page"
}
```

## Get Connector

**GET** `/v1/organizations/connectors/{connector_id}`

Retrieve one of the organization's Connectors by ID.

A connector the organization has removed returns `404`.

**Accepted credentials:** an Admin API key with the `read:connectors` or `read:org_audit` scope, or a Compliance Access Key with the `read:compliance_org_data` scope. That scope is accepted only while the Compliance API is enabled.

Every request must include the beta header `anthropic-beta: ce-connectors-2026-09-16`. A request without it returns `404`, exactly as if the endpoint did not exist. The Connectors API is in beta and is available to Claude Enterprise organizations only. It is not available to Claude Platform (Claude Console) organizations, or to organizations with HIPAA readiness enabled.

### Path parameters

- `connector_id: string`

  ID of the Connector (prefixed `mcpsrv_`).

### Query parameters

- `organization_id: optional string`

  For a `read:compliance_org_data` or `read:org_audit` key created for all of a parent organization's linked organizations: a child organization of that parent to read instead of the organization the key was created in, given as the organization's UUID or its `org_`-prefixed ID. A value that is neither returns a 400; an organization that is not a child of the key's parent, or where the Connectors API is not available, returns a 404. Any other key may pass only its own organization's ID here; another organization returns a 404. A key with no organization of its own must always pass `organization_id`.

### Headers

- `"anthropic-beta": array of AnthropicBeta`

  This endpoint is in beta: requests must send `ce-connectors-2026-09-16` in this header.

  - `string`

  - `"computer-use-2024-10-22"`

  - `"computer-use-2025-01-24"`

  - `"output-128k-2025-02-19"`

  - `"mcp-client-2025-04-04"`

  - `"mcp-client-2025-11-20"`

  - `"dev-full-thinking-2025-05-14"`

  - `"interleaved-thinking-2025-05-14"`

  - `"code-execution-2025-05-22"`

  - `"context-1m-2025-08-07"`

  - `"context-management-2025-06-27"`

  - `"model-context-window-exceeded-2025-08-26"`

  - `"fast-mode-2026-02-01"`

  - `"output-300k-2026-03-24"`

  - `"user-profiles-2026-03-24"`

  - `"user-profiles-2026-08-18"`

  - `"user-profiles-2026-09-04"`

  - `"advisor-tool-2026-03-01"`

  - `"managed-agents-2026-04-01"`

  - `"dreaming-2026-04-21"`

  - `"thinking-token-count-2026-05-13"`

  - `"server-side-fallback-2026-06-01"`

  - `"server-side-fallback-2026-07-01"`

  - `"fallback-credit-2026-06-01"`

  - `"fallback-credit-2026-07-01"`

  - `"agent-memory-2026-07-22"`

  - `"mid-conversation-tool-changes-2026-07-01"`

  - `"compact-2026-01-12"`

  - `"computer-use-2025-11-24"`

  - `"mcp-tunnels-2026-06-22"`

  - `"structured-outputs-2025-11-13"`

  - `"task-budgets-2026-03-13"`

  - `"thinking-display-updates-2026-08-18"`

  - `"mid-conversation-output-config-2026-07-01"`

  - `"thinking-binding-controls-2026-08-01"`

  - `"mid-conversation-system-clear-at-2026-08-21"`

  - `"compact-2026-09-04"`

  - `"inline-tools-2026-09-15"`

  - `"mcp-client-2026-09-15"`

  - `"ce-plugins-2026-09-01"`

  - `"spend-limit-reads-2026-09-26"`

  - `"telemetry-destinations-2026-08-11"`

  - `"webhooks-2026-10-07"`

  - `"admin-user-sign-out-2026-10-08"`

  - `"message-threads-2026-08-12"`

  - `"analytics-usage-cost-2026-08-24"`

  - `"experimental-claude-tag-2026-10-21"`

  - `"admin-ip-allowlist-2026-10-22"`

  - `"ce-claude-code-managed-settings-2026-10-06"`

  - `"ce-connectors-2026-09-16"`

  - `"ce-project-tags-2026-10-09"`

  - `"efs-2026-10-01"`

  - `"google-managed-data-controls-2026-09-01"`

  - `"mcp-client-2026-11-21"`

  - `"platform-efs-attestation-2026-11-05"`

  - `"resumption-2026-10-08"`

  - `"thinking-display-titles-2026-12-01"`

  - `"user-profiles-billing-2026-10-01"`

### Returns

- `BetaConnector object`

  A remote MCP server the organization has added. `enabled` is false exactly when
  `tool_policies` has a `*` entry of `blocked`, and `installation_source` is
  `directory` exactly when `directory_connector` is set.

  - `type: "connector"`

    Object type. Always `connector`.

    default: connector

  - `id: string`

    Tagged ID of the connector (`mcpsrv_` prefix).

  - `created_at: string`

    RFC 3339 datetime string: when the organization added the connector.

    format: date-time

  - `created_by: BetaConnectorUserActor or BetaConnectorAPIActor or BetaConnectorSystemActor or null`

    Who added the connector: a `user_actor` for a member, an `api_actor` for an Admin API key, or a `system_actor` for an automated Anthropic process (see its `service`). null when this is not known: a connector at the URL of one of the default connectors Anthropic adds to organizations, added before 2026-07-01 UTC, when either Anthropic or a member may have added it; or, rarely, one added by an account that no longer exists. A `user_actor`'s `name` and `email_address` are null once the person has left the organization or deleted their account.

    - `BetaConnectorUserActor object`

      A member of the organization, by identity only: their user ID, name and
      email address.

      - `type: "user_actor"`

        Actor type. Always `user_actor`.

        default: user_actor

      - `email_address: string or null`

        The member's email address; null if the account was deleted.

      - `name: string or null`

        The member's full name; null if not set or the account was deleted.

      - `user_id: string`

        Tagged ID of the user (`user_` prefix).

    - `BetaConnectorAPIActor object`

      The Admin API key that acted, identified by its ID.

      - `type: "api_actor"`

        Actor type. Always `api_actor`.

        default: api_actor

      - `api_key_id: string`

        Tagged ID of the API key (`apikey_` prefix).

    - `BetaConnectorSystemActor object`

      An automated Anthropic process, acting without a member or an API key.

      - `type: "system_actor"`

        Actor type. Always `system_actor`.

        default: system_actor

      - `service: string or null`

        Which Anthropic process acted: `default-connectors`, which adds an organization's default connectors, or `connector-migration`, which turned the organization's earlier Google integrations (Gmail, Google Calendar, Google Drive) into connectors. Always set on a Connector.

  - `directory_connector: BetaDirectoryConnector or null`

    The directory listing the connector was added from; null for a custom connector.

    - `type: "directory_connector"`

      Object type. Always `directory_connector`.

      default: directory_connector

    - `id: string`

      Tagged ID of the directory listing (`mcpd_` prefix). The same for every organization; distinct from the `mcpsrv_` ID an organization's enabled connector has.

    - `description: string or null`

      The listing's one-line description; null when the listing gives none, or once delisted.

    - `directory_url: string or null`

      The listing's page in the connector directory on claude.ai; null when the listing has no page yet, or once delisted.

    - `name: string or null`

      The listing's display name as members see it; when the directory no longer lists the connector, the name it last gave it, or null.

    - `url: string or null`

      The origin (scheme://host[:port]) of the server's URL, never its path or query; null when the listing has no fixed URL (none, or one chosen at enable time), or once delisted.

  - `enabled: boolean`

    The owner's on/off switch: false exactly when `tool_policies` has a `*` entry of `blocked`.

  - `installation_source: "custom" or "directory"`

    `directory` when added from a directory listing, otherwise `custom`.

    - `"custom"`

    - `"directory"`

  - `managed_auth: boolean`

    Whether managed sign-in through the organization's identity provider is on.

  - `name: string or null`

    Display name; null when it cannot currently be read.

  - `tool_policies: array of BetaConnectorToolPolicy`

    The most the owner lets members allow for each tool. A tool without an entry is unrestricted; `*` comes first, then entries by `tool_name`, each name once.

    - `max_permission: "allow" or "ask" or "blocked"`

      The most a member may choose for the tool: `allow` (Claude calls it without asking), `ask` (the member approves each call) or `blocked` (the tool cannot be used).

      - `"allow"`

      - `"ask"`

      - `"blocked"`

    - `tool_name: string`

      The tool's name, or `*` for the connector-wide default.

  - `updated_at: string`

    RFC 3339 datetime string: when the connector's name, URL or other settings last changed. Setting a tool restriction alone does not change it.

    format: date-time

  - `updated_by: BetaConnectorUserActor or BetaConnectorAPIActor or null`

    Who last changed the connector's own settings; null until someone has, or when the last change was Anthropic's. A `user_actor`'s `name` and `email_address` follow the same rule as on `created_by`.

    - `BetaConnectorUserActor object`

      A member of the organization, by identity only: their user ID, name and
      email address.

    - `BetaConnectorAPIActor object`

      The Admin API key that acted, identified by its ID.

  - `url: string or null`

    The origin (scheme://host[:port]) of the connector's URL, never its path or query; null when the stored URL has no publishable origin.

### Example

```bash
curl https://api.anthropic.com/v1/organizations/connectors/$CONNECTOR_ID \
    -H 'anthropic-version: 2026-10-21' \
    -H 'anthropic-beta: ce-connectors-2026-09-16' \
    -H "Authorization: Bearer $ANTHROPIC_API_KEY"
```

#### Response (200)

```json
{
  "id": "id",
  "created_at": "2019-12-27T18:11:19.117Z",
  "created_by": {
    "email_address": "email_address",
    "name": "name",
    "type": "user_actor",
    "user_id": "user_id"
  },
  "directory_connector": {
    "id": "id",
    "description": "description",
    "directory_url": "directory_url",
    "name": "name",
    "type": "directory_connector",
    "url": "url"
  },
  "enabled": true,
  "installation_source": "custom",
  "managed_auth": true,
  "name": "name",
  "tool_policies": [
    {
      "max_permission": "allow",
      "tool_name": "tool_name"
    }
  ],
  "type": "connector",
  "updated_at": "2019-12-27T18:11:19.117Z",
  "updated_by": {
    "email_address": "email_address",
    "name": "name",
    "type": "user_actor",
    "user_id": "user_id"
  },
  "url": "url"
}
```

## Domain types

### Beta Connector

- `BetaConnector object`

  A remote MCP server the organization has added. `enabled` is false exactly when
  `tool_policies` has a `*` entry of `blocked`, and `installation_source` is
  `directory` exactly when `directory_connector` is set.

  - `type: "connector"`

    Object type. Always `connector`.

    default: connector

  - `id: string`

    Tagged ID of the connector (`mcpsrv_` prefix).

  - `created_at: string`

    RFC 3339 datetime string: when the organization added the connector.

    format: date-time

  - `created_by: BetaConnectorUserActor or BetaConnectorAPIActor or BetaConnectorSystemActor or null`

    Who added the connector: a `user_actor` for a member, an `api_actor` for an Admin API key, or a `system_actor` for an automated Anthropic process (see its `service`). null when this is not known: a connector at the URL of one of the default connectors Anthropic adds to organizations, added before 2026-07-01 UTC, when either Anthropic or a member may have added it; or, rarely, one added by an account that no longer exists. A `user_actor`'s `name` and `email_address` are null once the person has left the organization or deleted their account.

    - `BetaConnectorUserActor object`

      A member of the organization, by identity only: their user ID, name and
      email address.

      - `type: "user_actor"`

        Actor type. Always `user_actor`.

        default: user_actor

      - `email_address: string or null`

        The member's email address; null if the account was deleted.

      - `name: string or null`

        The member's full name; null if not set or the account was deleted.

      - `user_id: string`

        Tagged ID of the user (`user_` prefix).

    - `BetaConnectorAPIActor object`

      The Admin API key that acted, identified by its ID.

      - `type: "api_actor"`

        Actor type. Always `api_actor`.

        default: api_actor

      - `api_key_id: string`

        Tagged ID of the API key (`apikey_` prefix).

    - `BetaConnectorSystemActor object`

      An automated Anthropic process, acting without a member or an API key.

      - `type: "system_actor"`

        Actor type. Always `system_actor`.

        default: system_actor

      - `service: string or null`

        Which Anthropic process acted: `default-connectors`, which adds an organization's default connectors, or `connector-migration`, which turned the organization's earlier Google integrations (Gmail, Google Calendar, Google Drive) into connectors. Always set on a Connector.

  - `directory_connector: BetaDirectoryConnector or null`

    The directory listing the connector was added from; null for a custom connector.

    - `type: "directory_connector"`

      Object type. Always `directory_connector`.

      default: directory_connector

    - `id: string`

      Tagged ID of the directory listing (`mcpd_` prefix). The same for every organization; distinct from the `mcpsrv_` ID an organization's enabled connector has.

    - `description: string or null`

      The listing's one-line description; null when the listing gives none, or once delisted.

    - `directory_url: string or null`

      The listing's page in the connector directory on claude.ai; null when the listing has no page yet, or once delisted.

    - `name: string or null`

      The listing's display name as members see it; when the directory no longer lists the connector, the name it last gave it, or null.

    - `url: string or null`

      The origin (scheme://host[:port]) of the server's URL, never its path or query; null when the listing has no fixed URL (none, or one chosen at enable time), or once delisted.

  - `enabled: boolean`

    The owner's on/off switch: false exactly when `tool_policies` has a `*` entry of `blocked`.

  - `installation_source: "custom" or "directory"`

    `directory` when added from a directory listing, otherwise `custom`.

    - `"custom"`

    - `"directory"`

  - `managed_auth: boolean`

    Whether managed sign-in through the organization's identity provider is on.

  - `name: string or null`

    Display name; null when it cannot currently be read.

  - `tool_policies: array of BetaConnectorToolPolicy`

    The most the owner lets members allow for each tool. A tool without an entry is unrestricted; `*` comes first, then entries by `tool_name`, each name once.

    - `max_permission: "allow" or "ask" or "blocked"`

      The most a member may choose for the tool: `allow` (Claude calls it without asking), `ask` (the member approves each call) or `blocked` (the tool cannot be used).

      - `"allow"`

      - `"ask"`

      - `"blocked"`

    - `tool_name: string`

      The tool's name, or `*` for the connector-wide default.

  - `updated_at: string`

    RFC 3339 datetime string: when the connector's name, URL or other settings last changed. Setting a tool restriction alone does not change it.

    format: date-time

  - `updated_by: BetaConnectorUserActor or BetaConnectorAPIActor or null`

    Who last changed the connector's own settings; null until someone has, or when the last change was Anthropic's. A `user_actor`'s `name` and `email_address` follow the same rule as on `created_by`.

    - `BetaConnectorUserActor object`

      A member of the organization, by identity only: their user ID, name and
      email address.

    - `BetaConnectorAPIActor object`

      The Admin API key that acted, identified by its ID.

  - `url: string or null`

    The origin (scheme://host[:port]) of the connector's URL, never its path or query; null when the stored URL has no publishable origin.

### Beta Connector API Actor

- `BetaConnectorAPIActor object`

  The Admin API key that acted, identified by its ID.

  - `type: "api_actor"`

    Actor type. Always `api_actor`.

    default: api_actor

  - `api_key_id: string`

    Tagged ID of the API key (`apikey_` prefix).

### Beta Connector Previously Removed Error Details

- `BetaConnectorPreviouslyRemovedErrorDetails object`

  - `error_code: "connector_previously_removed"`

### Beta Connector Requires Setup Error Details

- `BetaConnectorRequiresSetupErrorDetails object`

  - `error_code: "connector_requires_setup"`

  - `setup: "install_settings" or "oauth_client" or "organization_url" or 3 more`

    The input the connector needs: `url_choice`, a choice of URL; `organization_url`, an organization-specific URL; `oauth_client`, the organization's own OAuth client; `install_settings`, a choice of sign-in method or other install settings; `publisher_confirmation`, an owner's confirmation of its unverified publisher; `owner_account`, a signed-in owner's account. Values may be added, and any value means that an owner must enable the connector in claude.ai.

    - `"install_settings"`

    - `"oauth_client"`

    - `"organization_url"`

    - `"owner_account"`

    - `"publisher_confirmation"`

    - `"url_choice"`

### Beta Connector System Actor

- `BetaConnectorSystemActor object`

  An automated Anthropic process, acting without a member or an API key.

  - `type: "system_actor"`

    Actor type. Always `system_actor`.

    default: system_actor

  - `service: string or null`

    Which Anthropic process acted: `default-connectors`, which adds an organization's default connectors, or `connector-migration`, which turned the organization's earlier Google integrations (Gmail, Google Calendar, Google Drive) into connectors. Always set on a Connector.

### Beta Connector Tool Policy

- `BetaConnectorToolPolicy object`

  The most that members may allow for one tool, set by an owner. The `*` entry
  applies to tools without their own entry.

  - `max_permission: "allow" or "ask" or "blocked"`

    The most a member may choose for the tool: `allow` (Claude calls it without asking), `ask` (the member approves each call) or `blocked` (the tool cannot be used).

    - `"allow"`

    - `"ask"`

    - `"blocked"`

  - `tool_name: string`

    The tool's name, or `*` for the connector-wide default.

### Beta Connector Unavailable Error Details

- `BetaConnectorUnavailableErrorDetails object`

  - `error_code: "connector_unavailable"`

### Beta Connector User Actor

- `BetaConnectorUserActor object`

  A member of the organization, by identity only: their user ID, name and
  email address.

  - `type: "user_actor"`

    Actor type. Always `user_actor`.

    default: user_actor

  - `email_address: string or null`

    The member's email address; null if the account was deleted.

  - `name: string or null`

    The member's full name; null if not set or the account was deleted.

  - `user_id: string`

    Tagged ID of the user (`user_` prefix).

### Beta Directory Connector

- `BetaDirectoryConnector object`

  A connector's listing in the connector directory, embedded to identify a
  Connector Request, a Connector Request Block or the listing a Connector was added
  from. Not a resource of this API.

  - `type: "directory_connector"`

    Object type. Always `directory_connector`.

    default: directory_connector

  - `id: string`

    Tagged ID of the directory listing (`mcpd_` prefix). The same for every organization; distinct from the `mcpsrv_` ID an organization's enabled connector has.

  - `description: string or null`

    The listing's one-line description; null when the listing gives none, or once delisted.

  - `directory_url: string or null`

    The listing's page in the connector directory on claude.ai; null when the listing has no page yet, or once delisted.

  - `name: string or null`

    The listing's display name as members see it; when the directory no longer lists the connector, the name it last gave it, or null.

  - `url: string or null`

    The origin (scheme://host[:port]) of the server's URL, never its path or query; null when the listing has no fixed URL (none, or one chosen at enable time), or once delisted.

### Beta Too Many Connectors Error Details

- `BetaTooManyConnectorsErrorDetails object`

  - `error_code: "too_many_connectors"`

## Errors

### connector_previously_removed

HTTP status 400

- `error_code: "connector_previously_removed"`

  The organization enabled this connector earlier and has since removed it, and only an owner in claude.ai can enable it again, which approves the Connector Request.

  - `details: BetaConnectorPreviouslyRemovedErrorDetails`

    - `error_code: "connector_previously_removed"`

### connector_requires_setup

HTTP status 400

- `error_code: "connector_requires_setup"`

  Enabling the connector needs input that only claude.ai's settings can take, so it cannot be enabled through this API. An owner who enables it in claude.ai approves the Connector Request.

  - `details: BetaConnectorRequiresSetupErrorDetails`

    - `error_code: "connector_requires_setup"`

    - `setup: "install_settings" or "oauth_client" or "organization_url" or 3 more`

      The input the connector needs: `url_choice`, a choice of URL; `organization_url`, an organization-specific URL; `oauth_client`, the organization's own OAuth client; `install_settings`, a choice of sign-in method or other install settings; `publisher_confirmation`, an owner's confirmation of its unverified publisher; `owner_account`, a signed-in owner's account. Values may be added, and any value means that an owner must enable the connector in claude.ai.

      - `"install_settings"`

      - `"oauth_client"`

      - `"organization_url"`

      - `"owner_account"`

      - `"publisher_confirmation"`

      - `"url_choice"`

### connector_unavailable

HTTP status 400

- `error_code: "connector_unavailable"`

  The connector cannot be enabled for the organization, through this API or in claude.ai: for example, the connector directory no longer lists it or does not offer it to the organization. Deny the Connector Request so that the members waiting on it are answered.

  - `details: BetaConnectorUnavailableErrorDetails`

    - `error_code: "connector_unavailable"`

### too_many_connectors

HTTP status 400

- `error_code: "too_many_connectors"`

  The organization has more connectors than this endpoint can list or, with the `enabled` filter, more connector tool restrictions than it can filter by, and retrying will not help. The message says whether listing without `enabled` will.

  - `details: BetaTooManyConnectorsErrorDetails`

    - `error_code: "too_many_connectors"`

## Connectors › RBAC Roles

### List Connector RBAC Roles

**GET** `/v1/organizations/connectors/{connector_id}/rbac_roles`

List what each of the organization's RBAC Roles grants for one Connector.

There is one entry per RBAC Role the organization has, whether or not the role grants
the connector, in the order the List RBAC Roles endpoint returns the roles. RBAC Roles
limit only members whose organization role is `managed`. Such a member may use the
connector when any RBAC Role they hold grants it, and the Connector's `enabled` switch
and `tool_policies` still apply. An organization with no RBAC Roles gets an empty
list. Read a role's `display_name` with the Get RBAC Role endpoint, which needs its
own scopes.

An entry's `permission` is `unknown` when this endpoint did not determine that role's
access, because the role holds more permissions than this endpoint reads or was no
longer found when its permissions were read. Do not read `unknown` as `blocked`. Read
the page again, and if the value persists, list that role's permissions with the List
RBAC Role Permissions endpoint, which needs one of its own scopes, such as
`read:org_audit`.

**Accepted credentials:** an Admin API key with the `read:connectors` or `read:org_audit` scope, or a Compliance Access Key with the `read:compliance_org_data` scope. That scope is accepted only while the Compliance API is enabled.

Every request must include the beta header `anthropic-beta: ce-connectors-2026-09-16`. A request without it returns `404`, exactly as if the endpoint did not exist. The Connectors API is in beta and is available to Claude Enterprise organizations only. It is not available to Claude Platform (Claude Console) organizations, or to organizations with HIPAA readiness enabled.

#### Path parameters

- `connector_id: string`

  ID of the Connector (prefixed `mcpsrv_`).

#### Query parameters

- `limit: optional number`

  Page size; default 20, max 100.

  default: 20, minimum: 1, maximum: 100

- `organization_id: optional string`

  For a `read:compliance_org_data` or `read:org_audit` key created for all of a parent organization's linked organizations: a child organization of that parent to read instead of the organization the key was created in, given as the organization's UUID or its `org_`-prefixed ID. A value that is neither returns a 400; an organization that is not a child of the key's parent, or where the Connectors API is not available, returns a 404. Any other key may pass only its own organization's ID here; another organization returns a 404. A key with no organization of its own must always pass `organization_id`.

- `page: optional string`

  Opaque cursor from a previous response's `next_page`.

#### Headers

- `"anthropic-beta": array of AnthropicBeta`

  This endpoint is in beta: requests must send `ce-connectors-2026-09-16` in this header.

  - `string`

  - `"computer-use-2024-10-22"`

  - `"computer-use-2025-01-24"`

  - `"output-128k-2025-02-19"`

  - `"mcp-client-2025-04-04"`

  - `"mcp-client-2025-11-20"`

  - `"dev-full-thinking-2025-05-14"`

  - `"interleaved-thinking-2025-05-14"`

  - `"code-execution-2025-05-22"`

  - `"context-1m-2025-08-07"`

  - `"context-management-2025-06-27"`

  - `"model-context-window-exceeded-2025-08-26"`

  - `"fast-mode-2026-02-01"`

  - `"output-300k-2026-03-24"`

  - `"user-profiles-2026-03-24"`

  - `"user-profiles-2026-08-18"`

  - `"user-profiles-2026-09-04"`

  - `"advisor-tool-2026-03-01"`

  - `"managed-agents-2026-04-01"`

  - `"dreaming-2026-04-21"`

  - `"thinking-token-count-2026-05-13"`

  - `"server-side-fallback-2026-06-01"`

  - `"server-side-fallback-2026-07-01"`

  - `"fallback-credit-2026-06-01"`

  - `"fallback-credit-2026-07-01"`

  - `"agent-memory-2026-07-22"`

  - `"mid-conversation-tool-changes-2026-07-01"`

  - `"compact-2026-01-12"`

  - `"computer-use-2025-11-24"`

  - `"mcp-tunnels-2026-06-22"`

  - `"structured-outputs-2025-11-13"`

  - `"task-budgets-2026-03-13"`

  - `"thinking-display-updates-2026-08-18"`

  - `"mid-conversation-output-config-2026-07-01"`

  - `"thinking-binding-controls-2026-08-01"`

  - `"mid-conversation-system-clear-at-2026-08-21"`

  - `"compact-2026-09-04"`

  - `"inline-tools-2026-09-15"`

  - `"mcp-client-2026-09-15"`

  - `"ce-plugins-2026-09-01"`

  - `"spend-limit-reads-2026-09-26"`

  - `"telemetry-destinations-2026-08-11"`

  - `"webhooks-2026-10-07"`

  - `"admin-user-sign-out-2026-10-08"`

  - `"message-threads-2026-08-12"`

  - `"analytics-usage-cost-2026-08-24"`

  - `"experimental-claude-tag-2026-10-21"`

  - `"admin-ip-allowlist-2026-10-22"`

  - `"ce-claude-code-managed-settings-2026-10-06"`

  - `"ce-connectors-2026-09-16"`

  - `"ce-project-tags-2026-10-09"`

  - `"efs-2026-10-01"`

  - `"google-managed-data-controls-2026-09-01"`

  - `"mcp-client-2026-11-21"`

  - `"platform-efs-attestation-2026-11-05"`

  - `"resumption-2026-10-08"`

  - `"thinking-display-titles-2026-12-01"`

  - `"user-profiles-billing-2026-10-01"`

#### Returns

- `data: array of BetaConnectorRBACRole`

  - `type: "connector_rbac_role"`

    Object type. Always `connector_rbac_role`.

    default: connector_rbac_role

  - `connector_id: string`

    Tagged ID of the connector (`mcpsrv_` prefix).

  - `granted_via: "all_connectors" or "connector" or null`

    null when `permission` is `blocked` or `unknown`; otherwise `connector` when a tool-access grant of the role is on this connector or one of its tools, and `all_connectors` when only the role's grant on all connectors grants it. It says where a grant exists, not which grant set the level.

    - `"all_connectors"`

    - `"connector"`

  - `permission: "allow" or "ask" or "blocked" or 2 more`

    `allow` (members need not approve each tool call), `ask` (members approve tool calls), `blocked` (the role does not grant the connector), `custom` (the role grants some of the connector's tools individually) or `unknown` (this endpoint did not read the role's grants, because the role holds more permissions than this endpoint reads or was no longer found when its grants were read; list them with the List RBAC Role Permissions endpoint).

    - `"allow"`

    - `"ask"`

    - `"blocked"`

    - `"custom"`

    - `"unknown"`

  - `rbac_role_id: string`

    Tagged ID of the RBAC Role (`rbac_role_` prefix), as the RBAC Roles endpoints list it.

- `next_page: string or null`

  Token to provide in as `page` in the subsequent request to retrieve the next page of data.

#### Example

```bash
curl https://api.anthropic.com/v1/organizations/connectors/$CONNECTOR_ID/rbac_roles \
    -H 'anthropic-version: 2026-10-21' \
    -H 'anthropic-beta: ce-connectors-2026-09-16' \
    -H "Authorization: Bearer $ANTHROPIC_API_KEY"
```

##### Response (200)

```json
{
  "data": [
    {
      "connector_id": "connector_id",
      "granted_via": "all_connectors",
      "permission": "allow",
      "rbac_role_id": "rbac_role_id",
      "type": "connector_rbac_role"
    }
  ],
  "next_page": "next_page"
}
```