---
title: Cost
url: https://platform.claude.com/docs/en/api/beta/organization/analytics/cost
---

# Cost

## Get Cost By Dimension

**GET** `/v1/organizations/analytics/cost`

Get cost in USD across a date range, broken out by dimension.

Returns one row per combination of the requested `group_by[]`
dimensions (and time bucket, when `time_bucket_width` is set) that has
cost in the range, ranked by spend or ordered by time bucket; every
combination is returned across pages. With no `group_by[]` and no
`time_bucket_width`, a single row aggregates the whole range. Includes
all cost, whether or not it is attributable to a seat user. Requires an
API key with the `read:analytics` scope, or an Admin API key. This
endpoint is in beta and is not available to organizations with HIPAA
readiness enabled: their API requests return a 400 error. A parent
organization's report across its child organizations leaves out the child
organizations that have HIPAA readiness enabled. If the parent has child
organizations and all of them have HIPAA readiness enabled, the request
returns a 400 error.

### Query parameters

- `starting_at: string`

  Start of range, inclusive. RFC 3339 tz-aware. Must be no earlier than 2026-01-01T00:00:00Z and, on the first page, on a UTC day no more than 456 days before the current UTC day.

  format: date-time

- `"actor_ids[]": optional array of string`

  Filter to usage attributed to specific identities, by tagged ID: a `user_...`, `svac_...` (service account), or `apikey_...` ID. An `apikey_` entry matches only usage attributed to the key itself, not usage on that key attributed to a user or service account (use `api_key_ids[]` for every request a key authenticated). Federated identities have no tagged ID; select them with `actor_types[]`. Use `group_by[]=actor` to break out per-identity values.

  maxItems: 100

- `"actor_types[]": optional array of BetaAnalyticsActorType`

  Filter to usage attributed to specific kinds of identity. Use `group_by[]=actor_type` to break out per-kind values.

  maxItems: 100

  - `"api_actor"`

  - `"federated_actor"`

  - `"service_account_actor"`

  - `"user_actor"`

- `"agent_ids[]": optional array of string`

  Filter to usage incurred by sessions of specific Claude Managed Agents agents. Use `group_by[]=agent_id` to break out per-agent values.

  maxItems: 100

- `"api_key_ids[]": optional array of string`

  Filter to usage authenticated by specific API keys, by tagged API key ID (`apikey_...`), whichever identity the usage is attributed to. Include an empty entry (`api_key_ids[]=`) to also match usage that no API key authenticated. Use `group_by[]=api_key_id` to break out per-key values; usage without a key has a null `api_key_id`.

  maxItems: 100

- `"claude_project_ids[]": optional array of string`

  Filter to usage in specific claude.ai Projects, by Project ID (for example `claude_proj_...` or `chan_...`), matched exactly. Usage outside a Project never matches. Use `group_by[]=claude_project_id` to break out per-Project values.

  maxItems: 100

- `"claude_tag_categories[]": optional array of BetaAnalyticsClaudeTagCategory`

  Filter to Claude Tag (Claude in Slack) usage in specific spend categories. Usage with no category never matches. Use `group_by[]=claude_tag_category` to break out per-category values.

  maxItems: 100

  - `"dm"`

  - `"engaged"`

  - `"monitoring"`

  - `"proactive"`

  - `"scheduled"`

- `"claude_tag_user_ids[]": optional array of string`

  Filter to Claude Tag (Claude in Slack) usage attributed to specific Slack users, by Slack user ID (for example `U0123ABCDEF`), not claude.ai user ID. Usage that is not Claude Tag, and Claude Tag usage not attributed to a single user, never matches. Use `group_by[]=claude_tag_user_id` to break out per-user values.

  maxItems: 100

- `"context_windows[]": optional array of BetaAnalyticsContextWindow`

  Filter to specific context-window pricing tiers. Use `group_by[]=context_window` to break out per-tier values.

  maxItems: 100

  - `"0-200k"`

  - `"200k-1M"`

- `"deployment_ids[]": optional array of string`

  Filter to usage incurred by Claude Managed Agents sessions that specific deployments started. Use `group_by[]=deployment_id` to break out per-deployment values.

  maxItems: 100

- `ending_at: optional string`

  End of range, exclusive. Required when `time_bucket_width` is set. Without `time_bucket_width`, defaults to the earlier of now and `starting_at` + 31 days. The range may span at most 31 days. With `claude_project_id` or a tag in `group_by[]`, the limit can be lower and `ending_at` can be required: see the `claude_project_id` row field and `group_by[]`. A `starting_at` or `ending_at` in the last second of a minute, such as 23:59:59, counts as the start of the next minute.

  format: date-time

- `"environment_ids[]": optional array of string`

  Filter to usage incurred by Claude Managed Agents sessions that ran in specific environments. Use `group_by[]=environment_id` to break out per-environment values.

  maxItems: 100

- `exclude_deleted_users: optional boolean`

  If true, omit rows whose `actor` is a `user_actor` with `deleted: true`. Requires `group_by[]=actor`. Rows for other actor types, and rows whose `actor` is null, are always kept. A page may contain fewer than `limit` rows; use `has_more` and `next_page` to paginate as usual.

  default: false

- `"group_by[]": optional array of BetaAnalyticsCostGroupBy or string`

  Dimensions to break cost out by (at most 5, not counting `cost_type` and `token_type`): one row per combination of their values with cost in the range (and per time bucket, when `time_bucket_width` is set), every combination returned across pages rather than a capped top set. `cost_type` and `token_type` do not count toward `limit`: `cost_type` returns one row per cost component (tokens, web search, code execution, and `session_usage`, Claude Managed Agents session time); `token_type` returns one row per token type, each with `cost_type: "tokens"`; combining both returns the per-token-type rows plus the web-search, code-execution and session-usage rows. When omitted, a single row aggregates the whole range. Also takes up to 5 claude.ai Project tags, as `tags.claude_project[<key>]`, such as `tags.claude_project[cost_code]`; these don't count toward the 5 dimensions. `tags.claude_apps[<key>]` tags work the same way, and the two kinds share the limit of 5. A `tags.claude_apps[<key>]` tag shows the chat or session's value for usage with no `claude_project_id`, and otherwise the Project's value. If the Project has no value for the key, it's null. A value set on a chat or session while it's in that Project may or may not count. With `time_bucket_width` "1h" or "1m", `group_by[]` takes only 1 tag. Grouping by a tag has the date-range limits given on the `claude_project_id` row field, and cannot be combined with `group_by[]=rbac_group_id` or the `rbac_group_ids[]` filter. For those date-range limits, one `tags.claude_apps[<key>]` key counts as grouping by Project. Beside `claude_project_id`, it needs daily buckets or none. Beside a Project tag or another `tags.claude_apps[<key>]` key, it counts as another dimension for those limits, though not toward the 5 dimensions. For a parent organization's API key, or where the organization can't use these tags, a request that groups by one gets a 400.

  maxItems: 100

  - `BetaAnalyticsCostGroupBy = "actor" or "actor_type" or "agent_id" or 20 more`

    - `"actor"`

    - `"actor_type"`

    - `"agent_id"`

    - `"api_key_id"`

    - `"claude_project_id"`

    - `"claude_tag_category"`

    - `"claude_tag_user_id"`

    - `"context_window"`

    - `"cost_type"`

    - `"deployment_id"`

    - `"environment_id"`

    - `"inference_geo"`

    - `"model"`

    - `"organization_id"`

    - `"product"`

    - `"rbac_group_id"`

    - `"service_tier"`

    - `"session_id"`

    - `"slack_channel_id"`

    - `"speed"`

    - `"token_type"`

    - `"user_profile_id"`

    - `"workspace_id"`

  - `string`

- `"inference_geos[]": optional array of BetaAnalyticsInferenceGeoFilter`

  Filter to specific inference regions. `not_available` matches rows where the region is unset. Use `group_by[]=inference_geo` to break out per-region values.

  maxItems: 100

  - `"global"`

  - `"not_available"`

  - `"us"`

- `limit: optional number`

  Number of rows per page (1-1000, default 20). `cost_type`/`token_type` fan-out rows (cost endpoint only) do not count toward this limit, so `data` can exceed it.

  default: 20, minimum: 1, maximum: 1000

- `"models[]": optional array of string`

  Models to include. Defaults to all models. Use `group_by[]=model` to break out per-model values.

  maxItems: 100

- `order: optional BetaAnalyticsUsageCostSortOrder`

  Sort direction of the `order_by` metric, or of the time buckets when `order_by` is `time` and `time_bucket_width` is set. Defaults to `desc`.

  - `"asc"`

  - `"desc"`

- `order_by: optional BetaAnalyticsCostOrderBy`

  Row order. A metric ranks rows by that metric in the `order` direction. `time` orders rows by time bucket in the `order` direction (newest first by default) and, within a bucket, by `amount`, highest first. `time` takes effect only with `time_bucket_width`; without it, `time` is the same as `amount`. Defaults to `amount`.

  - `"amount"`

  - `"list_amount"`

  - `"time"`

- `"organization_ids[]": optional array of string`

  Filter a parent organization's report to specific child organizations, by organization UUID or `org_` ID; an ID that is not one of its child organizations matches nothing. The report leaves out child organizations with HIPAA readiness enabled, and naming one returns a 400 error. Requires an API key created at the parent organization level. Use `group_by[]=organization_id` to break out per-organization values.

  maxItems: 100

- `page: optional string`

  Opaque cursor from a previous response's `next_page` field.

- `"products[]": optional array of BetaAnalyticsUsageCostProductFilter`

  Product surfaces to include. Defaults to all products.

  maxItems: 100

  - `"chat"`

  - `"chat_cowork_unified"`

  - `"claude_code"`

  - `"claude_console"`

  - `"claude_design"`

  - `"claude_in_chrome"`

  - `"claude_meetings"`

  - `"claude_tag"`

  - `"cowork"`

  - `"managed_agents_api"`

  - `"message_batches_api"`

  - `"messages_api"`

  - `"office_agent"`

  - `"science"`

- `"rbac_group_ids[]": optional array of string`

  Filter to usage attributed to specific RBAC groups. Accepts tagged RBAC group IDs (`rbac_group_...`) or bare group UUIDs. A row matches when the user belonged to any of the listed groups on the (UTC) day the usage occurred; usage with no group attribution never matches.

  maxItems: 100

- `"service_tiers[]": optional array of BetaAnalyticsServiceTier`

  Filter to specific service tiers. Use `group_by[]=service_tier` to break out per-tier values.

  maxItems: 100

  - `"batch"`

  - `"flex"`

  - `"flex_discount"`

  - `"priority"`

  - `"priority_on_demand"`

  - `"standard"`

- `"session_ids[]": optional array of string`

  Filter to usage incurred by specific Claude Managed Agents sessions, by tagged session ID (`sesn_...`). Use `group_by[]=session_id` to break out per-session values.

  maxItems: 100

- `"slack_channel_ids[]": optional array of string`

  Filter to usage originating from specific Slack channels. Use `group_by[]=slack_channel_id` to break out per-channel values.

  maxItems: 100

- `"speeds[]": optional array of BetaAnalyticsSpeed`

  Filter to fast or standard inference mode. Use `group_by[]=speed` to break out per-mode values.

  maxItems: 100

  - `"fast"`

  - `"standard"`

- `tags: optional object`

  Filters by tag value. `tags[claude_project][cost_code][]=CC4410` matches the tags of the claude.ai Project the usage ran in. `tags[claude_apps][cost_code][]=CC4410` matches the value that `tags.claude_apps[cost_code]` shows in `group_by[]`. Values for one key combine with OR, and different keys combine with AND. An empty value matches usage with no value for that key. A request may hold at most 20 values across all keys. A filter's keys and values are part of the URL, so they can appear in request logs. For a parent organization's API key, or where the organization can't use these tags, a request with this filter gets a 400.

  - `claude_apps: optional map[array of string]`

  - `claude_project: optional map[array of string]`

- `time_bucket_width: optional BetaAnalyticsTimeBucketWidth`

  Time-bucket granularity. When set, rows are returned per time bucket (one per bucket and dimension combination with usage) and each row's `starting_at` and `ending_at` are that bucket's bounds; the time bucket counts toward `limit`. `ending_at` is required when `time_bucket_width` is set, and with `time_bucket_width="1m"` the range may span at most 24 hours, or 6 hours when `group_by[]` has `claude_project_id` or a tag. When omitted, each row aggregates the requested range with `starting_at` and `ending_at` each rounded down to the hour.

  - `"1d"`

  - `"1h"`

  - `"1m"`

- `"user_profile_ids[]": optional array of string`

  Filter to usage attributed to specific user profiles, by tagged user profile ID (`uprof_...`). Use `group_by[]=user_profile_id` to break out per-profile values.

  maxItems: 100

- `"workspace_ids[]": optional array of string`

  Filter to usage in specific workspaces, by tagged workspace ID (`wrkspc_...`). Use `group_by[]=workspace_id` to break out per-workspace values.

  maxItems: 100

### Headers

- `"anthropic-version": optional string`

  The version of the Claude API you want to use.

  Read more about versioning and our version history [here](https://platform.claude.com/docs/en/api/versioning?sdk=http).

- `"anthropic-beta": array of AnthropicBeta`

  This endpoint is in beta: requests must send `analytics-usage-cost-2026-08-24` in this header.

  - `string`

  - `"computer-use-2024-10-22"`

  - `"computer-use-2025-01-24"`

  - `"output-128k-2025-02-19"`

  - `"mcp-client-2025-04-04"`

  - `"mcp-client-2025-11-20"`

  - `"dev-full-thinking-2025-05-14"`

  - `"interleaved-thinking-2025-05-14"`

  - `"code-execution-2025-05-22"`

  - `"context-1m-2025-08-07"`

  - `"context-management-2025-06-27"`

  - `"model-context-window-exceeded-2025-08-26"`

  - `"fast-mode-2026-02-01"`

  - `"output-300k-2026-03-24"`

  - `"user-profiles-2026-03-24"`

  - `"user-profiles-2026-08-18"`

  - `"user-profiles-2026-09-04"`

  - `"advisor-tool-2026-03-01"`

  - `"managed-agents-2026-04-01"`

  - `"dreaming-2026-04-21"`

  - `"thinking-token-count-2026-05-13"`

  - `"server-side-fallback-2026-06-01"`

  - `"server-side-fallback-2026-07-01"`

  - `"fallback-credit-2026-06-01"`

  - `"fallback-credit-2026-07-01"`

  - `"agent-memory-2026-07-22"`

  - `"mid-conversation-tool-changes-2026-07-01"`

  - `"compact-2026-01-12"`

  - `"computer-use-2025-11-24"`

  - `"mcp-tunnels-2026-06-22"`

  - `"structured-outputs-2025-11-13"`

  - `"task-budgets-2026-03-13"`

  - `"thinking-display-updates-2026-08-18"`

  - `"mid-conversation-output-config-2026-07-01"`

  - `"thinking-binding-controls-2026-08-01"`

  - `"mid-conversation-system-clear-at-2026-08-21"`

  - `"compact-2026-09-04"`

  - `"inline-tools-2026-09-15"`

  - `"mcp-client-2026-09-15"`

  - `"ce-plugins-2026-09-01"`

  - `"spend-limit-reads-2026-09-26"`

  - `"telemetry-destinations-2026-08-11"`

  - `"webhooks-2026-10-07"`

  - `"admin-user-sign-out-2026-10-08"`

  - `"message-threads-2026-08-12"`

  - `"analytics-usage-cost-2026-08-24"`

  - `"experimental-claude-tag-2026-10-21"`

  - `"admin-ip-allowlist-2026-10-22"`

  - `"ce-claude-code-managed-settings-2026-10-06"`

  - `"ce-connectors-2026-09-16"`

  - `"ce-project-tags-2026-10-09"`

  - `"efs-2026-10-01"`

  - `"google-managed-data-controls-2026-09-01"`

  - `"mcp-client-2026-11-21"`

  - `"platform-efs-attestation-2026-11-05"`

  - `"resumption-2026-10-08"`

  - `"thinking-display-titles-2026-12-01"`

  - `"user-profiles-billing-2026-10-01"`

### Returns

- `data: array of BetaAnalyticsCostItem`

  Rows for this page, in the order set by `order_by` and `order`: one per combination of the `group_by[]` dimensions (and per time bucket, when `time_bucket_width` is set) with usage or cost in the range, or a single row when neither is set. Rows split out by `cost_type` or `token_type` (cost endpoint only) stay adjacent and are ranked as one unit.

  - `cost: BetaAnalyticsCostMetrics`

    Cost for this row.

    - `amount: string`

      Amount (post-discount, pre-credit) in fractional cents (minor units).

    - `currency: string`

      Currency code for the cost amount. Currently always `"USD"`.

      default: USD

    - `list_amount: string`

      List-price amount (pre-discount) in fractional cents.

    - `requests: number or null`

      Number of API requests in this row's scope. Null when `group_by` includes `cost_type` or `token_type` (the count has no per-component attribution; read it from the ungrouped response). For sandbox / code-execution events, this counts execution spans rather than HTTP requests (these rows surface with `product: null`).

  - `ending_at: string`

    End of the period this row covers (exclusive), as an RFC 3339 UTC timestamp: the end of the row's time bucket when a time-bucket width is set; otherwise the requested `ending_at` (or, when omitted, the earlier of now and `starting_at` plus 31 days) rounded down to the hour, because without a time bucket the report covers whole hours.

    format: date-time

  - `group: BetaAnalyticsCostGroup`

    The dimension values this row's cost is broken out by.

    - `actor: BetaAnalyticsActor or null`

      The identity the usage is attributed to: the user if one is attributed, else the service account, else the federated (cloud-platform) identity, else the API key. Populated only when `actor` is in `group_by[]`; null for usage with no attributable identity, and for users' and federated identities' usage when the reader is a member who can see only some workspaces. Distinct identities the server cannot render also read null, each as its own row.

      - `BetaAnalyticsReportUserActor object`

        - `type: "user_actor"`

          Actor type. Always `"user_actor"`.

        - `deleted: boolean`

          True when the account has been deleted, or when the user is no longer a member of the organization or its associated organizations (for example, their membership was removed or they were deprovisioned via your identity provider). `email_address` and `name` follow the rules described on those fields. The `user_id` is still populated for reconciliation.

        - `email_address: string or null`

          The user's current email address, including for most users who are no longer members of the organization. Null when the account has been deleted and for system-minted service accounts. Can also be withheld (null) for a user who is no longer a member.

        - `name: string or null`

          The user's current full name. `"Deleted User"` when the account has been deleted, or when the user is no longer a member and the organization hides removed users' names. Otherwise null when the user has not set one, or when `email_address` is withheld.

        - `user_id: string`

          Tagged user ID.

      - `BetaAnalyticsServiceAccountActor object`

        - `type: "service_account_actor"`

        - `service_account_id: string`

          Tagged service account ID.

      - `BetaAnalyticsFederatedActor object`

        - `type: "federated_actor"`

        - `provider: BetaAnalyticsFederatedActorProvider`

          The trusted provider that asserted the caller's identity.

          - `BetaAnalyticsFederatedActorAWSProvider object`

            - `type: "aws"`

            - `account_id: string`

              The AWS account the organization is bound to.

            - `signed_principal: string`

              The AWS-signed ARN of the IAM principal that made the requests.

          - `BetaAnalyticsFederatedActorAzureProvider object`

            - `type: "azure"`

            - `subscription_id: string`

              The Azure subscription the organization is bound to.

          - `BetaAnalyticsFederatedActorGCPProvider object`

            - `type: "gcp"`

            - `project_number: string`

              The Google Cloud project the organization is bound to.

          - `BetaAnalyticsFederatedActorOIDCProvider object`

            - `type: "oidc"`

            - `issuer: string or null`

              The federation issuer's URL.

        - `subject: string or null`

          The provider's identifier for the caller: on `aws`, the IAM principal ARN (one role is one actor across its sessions); on `gcp`, the caller's IAM principal identifier as Google Cloud reports it, such as `serviceAccount:<email>`, `user:<email>`, or a `principal://...` URI.

      - `BetaAnalyticsAPIActor object`

        - `type: "api_actor"`

        - `api_key_id: string`

          Tagged API key ID.

    - `actor_type: BetaAnalyticsActorType or null`

      Kind of identity the usage is attributed to; matches `actor.type` when `actor` is set. Populated only when `actor_type` is in `group_by[]`.

      - `"api_actor"`

      - `"federated_actor"`

      - `"service_account_actor"`

      - `"user_actor"`

    - `agent_id: string or null`

      Claude Managed Agents agent whose session incurred the usage. Populated only when `agent_id` is in `group_by[]`; null for usage outside a managed session.

    - `api_key_id: string or null`

      API key that authenticated the requests, as a tagged API key ID, whichever identity `actor` resolves to. Populated only when `api_key_id` is in `group_by[]`; null for usage not authenticated by an API key.

    - `claude_project_id: string or null`

      claude.ai Project the usage ran in, as its Project ID (for example `claude_proj_...` or `chan_...`), never the Project name. Claude Enterprise organizations only: where the organization can't use this dimension, a request that groups or filters by it gets a 400. Null unless `claude_project_id` is in `group_by[]`; also null for usage outside a Project, for products that do not record a Project, for most usage from before Project IDs were captured, and for some usage that had no Project assigned when it ran. Grouping by it cannot be combined with `group_by[]=rbac_group_id` or the `rbac_group_ids[]` filter. Grouped only by it, by Project tags, or by both (on `/cost`, `cost_type` and `token_type` don't count as other dimensions), the date range may span at most 3 days with `time_bucket_width` "1h" and at most 6 hours with "1m"; a parent organization's API key can group by it only with daily buckets or none, and can't group by a Project tag. Grouping by it or a Project tag with any other dimension needs daily buckets or none, an `ending_at`, and a date range of at most 3 days; a parent organization's API key can't group that way.

    - `claude_tag_category: BetaAnalyticsClaudeTagCategory or null`

      Claude Tag (Claude in Slack) spend category: `engaged` (a person addressed Claude in a channel or thread), `proactive` (Claude responded without being addressed), `scheduled` (a scheduled routine ran), `monitoring` (Claude watching a channel it was asked to monitor), or `dm` (direct messages with Claude). Populated only when `claude_tag_category` is in `group_by[]`; null for usage that is not Claude Tag. New categories may be added over time.

      - `"dm"`

      - `"engaged"`

      - `"monitoring"`

      - `"proactive"`

      - `"scheduled"`

    - `claude_tag_user_id: string or null`

      Slack user ID (for example `U0123ABCDEF`) of the member the Claude Tag (Claude in Slack) usage is attributed to, not a claude.ai user ID. Populated only when `claude_tag_user_id` is in `group_by[]`; null for usage that is not Claude Tag and for Claude Tag usage that is not attributed to a single user (for example `monitoring`, and `proactive` usage Claude initiated), so per-user rows can sum to less than the Claude Tag total. Cannot be combined with `group_by[]=rbac_group_id` or the `rbac_group_ids[]` filter.

    - `context_window: BetaAnalyticsContextWindow or null`

      Context-window pricing tier of the usage or cost. Null unless `context_window` is in `group_by[]`; it can also be null on grouped rows with no context-window tier, such as code execution.

      - `"0-200k"`

      - `"200k-1M"`

    - `cost_type: BetaAnalyticsGroupedCostType or null`

      Cost component breakdown; null when returning the combined total.

      - `"code_execution"`

      - `"session_usage"`

      - `"tokens"`

      - `"web_search"`

    - `deployment_id: string or null`

      Deployment that started the Claude Managed Agents session. Populated only when `deployment_id` is in `group_by[]`; null for usage outside a managed session and for sessions no deployment started.

    - `environment_id: string or null`

      Claude Managed Agents environment the session ran in. Populated only when `environment_id` is in `group_by[]`; null for usage outside a managed session.

    - `inference_geo: BetaAnalyticsUsageCostInferenceGeo or null`

      Inference region of the usage or cost. Null unless `inference_geo` is in `group_by[]`; it can also be null on grouped rows where the region is not set (the rows that `inference_geos[]=not_available` matches).

      - `"global"`

      - `"us"`

    - `model: string or null`

      Model that produced the usage or cost, as a model name in the form the `models[]` filter accepts (for example, `claude-opus-5-5`). Null unless `model` is in `group_by[]`; it can also be null on grouped rows whose usage or cost is not attributed to a specific model, such as code execution or some flat fees.

    - `organization_id: string or null`

      UUID of the child organization the usage belongs to, on a parent organization's report across its children. Null unless `organization_id` is in `group_by[]`.

    - `product: string or null`

      Product surface that produced the usage or cost. Null unless product is in `group_by[]`; it can also be null on grouped rows whose usage cannot be attributed to a known surface. Values include `chat`, `claude_code`, `cowork`, `office_agent`, `claude_in_chrome`, `claude_design`, `claude_tag`, `chat_cowork_unified`, `claude_meetings`, and `science`. `claude_tag` is Claude Tag, the Claude product in Slack. `chat_cowork_unified` is Chat and Cowork unified, Cowork's features inside claude.ai chat: chat and Cowork usage by a member who has it turned on is reported under this value instead of `chat` or `cowork`. It is accepted as a filter only where Chat and Cowork unified is available. `claude_meetings` is work that Claude Meetings runs for the organization rather than for a user account. Some of that work is reported under `claude_code` instead, including work from before the organization's reports began to show `claude_meetings`. Other Claude Meetings usage, such as Claude using a member's connectors in a meeting, is reported as a member's own usage and not under `claude_meetings`. `science` is Claude Science. Use of the Claude Science plugin in chat and Cowork can be reported under `chat`, `cowork`, or `chat_cowork_unified` instead. `cc_security_autopatch` is work that Claude Security runs for the organization. Some unattributed usage is reported as "other".

    - `rbac_group_id: string or null`

      RBAC group (team) the usage is attributed to, in the public tagged `rbac_group_...` spelling — the same spelling the activity resources use for this key, so the same team has one id across resources and it round-trips as an `rbac_group_ids[]` filter value. Populated only when `rbac_group_id` is in `group_by[]`. Any-membership semantics: a user in several groups contributes their full usage to each of those groups' rows, so the named-group rows overlap and their sum can exceed the org total. A null value is the single unassigned row: users in no group on that (UTC) day. For the true org total, run the same query without `group_by[]`.

    - `service_tier: BetaAnalyticsServiceTier or null`

      Service tier the usage was served at. Populated only when `service_tier` is in `group_by[]`; null for usage with no service tier (for example, code execution).

      - `"batch"`

      - `"flex"`

      - `"flex_discount"`

      - `"priority"`

      - `"priority_on_demand"`

      - `"standard"`

    - `session_id: string or null`

      Claude Managed Agents session that incurred the usage. Populated only when `session_id` is in `group_by[]`; null for usage outside a managed session.

    - `slack_channel_id: string or null`

      Slack channel the usage originated from. Populated only when `slack_channel_id` is in `group_by[]`; null for usage outside Slack, for some Claude Tag usage that has no channel recorded, and for usage recorded before channel attribution was enabled.

    - `speed: BetaAnalyticsSpeed or null`

      Inference speed mode of the usage or cost: `fast` or `standard`. Null unless `speed` is in `group_by[]`.

      - `"fast"`

      - `"standard"`

    - `tags: map[map[string]] or null`

      The row's value for each tag in `group_by[]`, under its namespace, as in `{"claude_project": {"cost_code": "CC4410"}}`. A value is null for usage with no value for that key. Keys match ignoring case, so a row's key can differ in case from the key you sent. Under `claude_apps`, a value that isn't one of the key's values shows as `anthropic:unknown:<id>`, where `<id>` is the value's ID, or as `anthropic:unknown` if it has no ID. You can filter on these labels. Null unless a tag is in `group_by[]`.

    - `token_type: BetaAnalyticsTokenType or null`

      Token type when `cost_type` is `tokens`; null otherwise.

      - `"cache_creation.ephemeral_1h_input_tokens"`

      - `"cache_creation.ephemeral_5m_input_tokens"`

      - `"cache_read_input_tokens"`

      - `"output_tokens"`

      - `"uncached_input_tokens"`

    - `user_profile_id: string or null`

      User profile the usage was attributed to, as a tagged `uprof_` ID. Populated only when `user_profile_id` is in `group_by[]`; null for usage that named no profile.

    - `workspace_id: string or null`

      Workspace the usage occurred in, as a tagged workspace ID, including a Claude Platform organization's default workspace. Populated only when `workspace_id` is in `group_by[]`; null for usage in a Claude Enterprise organization's default workspace, which is its only workspace.

  - `starting_at: string`

    Start of the period this row covers (inclusive), as an RFC 3339 UTC timestamp: the start of the row's time bucket when a time-bucket width is set, otherwise the requested `starting_at` rounded down to the hour.

    format: date-time

- `data_refreshed_at: string or null`

  RFC 3339 timestamp of the export this response was served from. Null when no export yet covers any part of the requested range, in which case `data` is empty. Data beyond this watermark is incomplete; for stable results, set `ending_at` to this value or earlier. Data is typically refreshed every 4 hours. Values can be revised as late events arrive and reconciliation runs, until about 7 days after the end of the calendar month the usage falls in; for example, values for October 1 can change until about November 7.

  format: date-time

- `has_more: boolean`

  Whether another page is available. When true, pass `next_page` as the `page` parameter to fetch it.

- `next_page: string or null`

  Opaque cursor for the next page, or null when `has_more` is false. Pass it as the `page` parameter, keeping the other parameters unchanged. A cursor can expire after the underlying data refreshes; the request then returns HTTP 410 and pagination must restart from the first page.

### Errors

Any method can also return the general [HTTP errors](https://platform.claude.com/docs/en/api/errors?sdk=http).

Each code below is the value of `error.details.error_code` in the response body.

- `cmek_key_disabled` (HTTP status 400)

  The workspace's customer-managed encryption key is disabled or revoked. Re-enable the key, then retry.

### Example

```bash
curl -G https://api.anthropic.com/v1/organizations/analytics/cost \
    -H 'anthropic-version: 2026-10-21' \
    -H 'anthropic-beta: analytics-usage-cost-2026-08-24' \
    -H "Authorization: Bearer $ANTHROPIC_API_KEY" \
    -d 'starting_at=2026-09-01T00:00:00Z'
```

#### Response (200)

```json
{
  "data": [
    {
      "cost": {
        "amount": "41280.000000",
        "currency": "USD",
        "list_amount": "51600.000000",
        "requests": 128
      },
      "ending_at": "2026-10-01T00:00:00Z",
      "group": {
        "actor": {
          "deleted": false,
          "email_address": "user@example.com",
          "name": "Jane Doe",
          "type": "user_actor",
          "user_id": "user_01WxYzAbCdEfGhJkMnPqRsTu"
        },
        "actor_type": "user_actor",
        "agent_id": "agent_01VHd3EAGJ6PLkP9LM7DDu3f",
        "api_key_id": "apikey_01BcDeFgHjKmNpQrStUvWxYz",
        "claude_project_id": "claude_proj_01Nm7PqRsTuVwXyZaBcDeFgH",
        "claude_tag_category": "dm",
        "claude_tag_user_id": "U0123ABCDEF",
        "context_window": "0-200k",
        "cost_type": "tokens",
        "deployment_id": "depl_01JFC6ihzZHtAuyHsaENdJhY",
        "environment_id": "env_017oTjuGedHtjhJauVC5xGJD",
        "inference_geo": "global",
        "model": "claude-opus-5-5",
        "organization_id": "12345678-1234-5678-1234-567812345678",
        "product": "chat",
        "rbac_group_id": "rbac_group_012rppKaSVsmTo6NqRDXQXNF",
        "service_tier": "standard",
        "session_id": "sesn_0187kPDyNCwibNNvfaPEApCJ",
        "slack_channel_id": "C0123ABCDEF",
        "speed": "fast",
        "tags": {
          "foo": {
            "foo": "string"
          }
        },
        "token_type": "cache_creation.ephemeral_1h_input_tokens",
        "user_profile_id": "uprof_01M33NeYUQK2WV9PpYcsPHLi",
        "workspace_id": "wrkspc_01AbCdEfGhJkLmNpQrStUvWx"
      },
      "starting_at": "2026-09-01T00:00:00Z"
    }
  ],
  "data_refreshed_at": "2026-10-01T04:02:11Z",
  "has_more": true,
  "next_page": "next_page"
}
```

### Example (Claude Platform on AWS)

```bash
curl -G https://aws-external-anthropic.$AWS_REGION.api.aws/v1/organizations/analytics/cost \
    -H 'anthropic-version: 2026-10-21' \
    -H 'anthropic-beta: analytics-usage-cost-2026-08-24' \
    --aws-sigv4 "aws:amz:$AWS_REGION:aws-external-anthropic" \
    --user "$AWS_ACCESS_KEY_ID:$AWS_SECRET_ACCESS_KEY" \
    -H "x-amz-security-token: $AWS_SESSION_TOKEN" \
    -H "anthropic-workspace-id: $ANTHROPIC_AWS_WORKSPACE_ID" \
    -d 'starting_at=2026-09-01T00:00:00Z'
```

### Example (Google Cloud, Anthropic managed)

```bash
curl -G https://claude.googleapis.com/v1/projects/$ANTHROPIC_GOOGLE_CLOUD_PROJECT/locations/global/claudeOrganization/invoke/v1/organizations/analytics/cost \
    -H 'anthropic-version: 2026-10-21' \
    -H 'anthropic-beta: analytics-usage-cost-2026-08-24' \
    -H "Authorization: Bearer $(gcloud auth application-default print-access-token)" \
    -d 'starting_at=2026-09-01T00:00:00Z'
```

## Domain types

### Beta Analytics Cost Group

- `BetaAnalyticsCostGroup object`

  The dimension values one cost row is broken out by, including
  `cost_type` and `token_type`.

  - `actor: BetaAnalyticsActor or null`

    The identity the usage is attributed to: the user if one is attributed, else the service account, else the federated (cloud-platform) identity, else the API key. Populated only when `actor` is in `group_by[]`; null for usage with no attributable identity, and for users' and federated identities' usage when the reader is a member who can see only some workspaces. Distinct identities the server cannot render also read null, each as its own row.

    - `BetaAnalyticsReportUserActor object`

      - `type: "user_actor"`

        Actor type. Always `"user_actor"`.

      - `deleted: boolean`

        True when the account has been deleted, or when the user is no longer a member of the organization or its associated organizations (for example, their membership was removed or they were deprovisioned via your identity provider). `email_address` and `name` follow the rules described on those fields. The `user_id` is still populated for reconciliation.

      - `email_address: string or null`

        The user's current email address, including for most users who are no longer members of the organization. Null when the account has been deleted and for system-minted service accounts. Can also be withheld (null) for a user who is no longer a member.

      - `name: string or null`

        The user's current full name. `"Deleted User"` when the account has been deleted, or when the user is no longer a member and the organization hides removed users' names. Otherwise null when the user has not set one, or when `email_address` is withheld.

      - `user_id: string`

        Tagged user ID.

    - `BetaAnalyticsServiceAccountActor object`

      - `type: "service_account_actor"`

      - `service_account_id: string`

        Tagged service account ID.

    - `BetaAnalyticsFederatedActor object`

      - `type: "federated_actor"`

      - `provider: BetaAnalyticsFederatedActorProvider`

        The trusted provider that asserted the caller's identity.

        - `BetaAnalyticsFederatedActorAWSProvider object`

          - `type: "aws"`

          - `account_id: string`

            The AWS account the organization is bound to.

          - `signed_principal: string`

            The AWS-signed ARN of the IAM principal that made the requests.

        - `BetaAnalyticsFederatedActorAzureProvider object`

          - `type: "azure"`

          - `subscription_id: string`

            The Azure subscription the organization is bound to.

        - `BetaAnalyticsFederatedActorGCPProvider object`

          - `type: "gcp"`

          - `project_number: string`

            The Google Cloud project the organization is bound to.

        - `BetaAnalyticsFederatedActorOIDCProvider object`

          - `type: "oidc"`

          - `issuer: string or null`

            The federation issuer's URL.

      - `subject: string or null`

        The provider's identifier for the caller: on `aws`, the IAM principal ARN (one role is one actor across its sessions); on `gcp`, the caller's IAM principal identifier as Google Cloud reports it, such as `serviceAccount:<email>`, `user:<email>`, or a `principal://...` URI.

    - `BetaAnalyticsAPIActor object`

      - `type: "api_actor"`

      - `api_key_id: string`

        Tagged API key ID.

  - `actor_type: BetaAnalyticsActorType or null`

    Kind of identity the usage is attributed to; matches `actor.type` when `actor` is set. Populated only when `actor_type` is in `group_by[]`.

    - `"api_actor"`

    - `"federated_actor"`

    - `"service_account_actor"`

    - `"user_actor"`

  - `agent_id: string or null`

    Claude Managed Agents agent whose session incurred the usage. Populated only when `agent_id` is in `group_by[]`; null for usage outside a managed session.

  - `api_key_id: string or null`

    API key that authenticated the requests, as a tagged API key ID, whichever identity `actor` resolves to. Populated only when `api_key_id` is in `group_by[]`; null for usage not authenticated by an API key.

  - `claude_project_id: string or null`

    claude.ai Project the usage ran in, as its Project ID (for example `claude_proj_...` or `chan_...`), never the Project name. Claude Enterprise organizations only: where the organization can't use this dimension, a request that groups or filters by it gets a 400. Null unless `claude_project_id` is in `group_by[]`; also null for usage outside a Project, for products that do not record a Project, for most usage from before Project IDs were captured, and for some usage that had no Project assigned when it ran. Grouping by it cannot be combined with `group_by[]=rbac_group_id` or the `rbac_group_ids[]` filter. Grouped only by it, by Project tags, or by both (on `/cost`, `cost_type` and `token_type` don't count as other dimensions), the date range may span at most 3 days with `time_bucket_width` "1h" and at most 6 hours with "1m"; a parent organization's API key can group by it only with daily buckets or none, and can't group by a Project tag. Grouping by it or a Project tag with any other dimension needs daily buckets or none, an `ending_at`, and a date range of at most 3 days; a parent organization's API key can't group that way.

  - `claude_tag_category: BetaAnalyticsClaudeTagCategory or null`

    Claude Tag (Claude in Slack) spend category: `engaged` (a person addressed Claude in a channel or thread), `proactive` (Claude responded without being addressed), `scheduled` (a scheduled routine ran), `monitoring` (Claude watching a channel it was asked to monitor), or `dm` (direct messages with Claude). Populated only when `claude_tag_category` is in `group_by[]`; null for usage that is not Claude Tag. New categories may be added over time.

    - `"dm"`

    - `"engaged"`

    - `"monitoring"`

    - `"proactive"`

    - `"scheduled"`

  - `claude_tag_user_id: string or null`

    Slack user ID (for example `U0123ABCDEF`) of the member the Claude Tag (Claude in Slack) usage is attributed to, not a claude.ai user ID. Populated only when `claude_tag_user_id` is in `group_by[]`; null for usage that is not Claude Tag and for Claude Tag usage that is not attributed to a single user (for example `monitoring`, and `proactive` usage Claude initiated), so per-user rows can sum to less than the Claude Tag total. Cannot be combined with `group_by[]=rbac_group_id` or the `rbac_group_ids[]` filter.

  - `context_window: BetaAnalyticsContextWindow or null`

    Context-window pricing tier of the usage or cost. Null unless `context_window` is in `group_by[]`; it can also be null on grouped rows with no context-window tier, such as code execution.

    - `"0-200k"`

    - `"200k-1M"`

  - `cost_type: BetaAnalyticsGroupedCostType or null`

    Cost component breakdown; null when returning the combined total.

    - `"code_execution"`

    - `"session_usage"`

    - `"tokens"`

    - `"web_search"`

  - `deployment_id: string or null`

    Deployment that started the Claude Managed Agents session. Populated only when `deployment_id` is in `group_by[]`; null for usage outside a managed session and for sessions no deployment started.

  - `environment_id: string or null`

    Claude Managed Agents environment the session ran in. Populated only when `environment_id` is in `group_by[]`; null for usage outside a managed session.

  - `inference_geo: BetaAnalyticsUsageCostInferenceGeo or null`

    Inference region of the usage or cost. Null unless `inference_geo` is in `group_by[]`; it can also be null on grouped rows where the region is not set (the rows that `inference_geos[]=not_available` matches).

    - `"global"`

    - `"us"`

  - `model: string or null`

    Model that produced the usage or cost, as a model name in the form the `models[]` filter accepts (for example, `claude-opus-5-5`). Null unless `model` is in `group_by[]`; it can also be null on grouped rows whose usage or cost is not attributed to a specific model, such as code execution or some flat fees.

  - `organization_id: string or null`

    UUID of the child organization the usage belongs to, on a parent organization's report across its children. Null unless `organization_id` is in `group_by[]`.

  - `product: string or null`

    Product surface that produced the usage or cost. Null unless product is in `group_by[]`; it can also be null on grouped rows whose usage cannot be attributed to a known surface. Values include `chat`, `claude_code`, `cowork`, `office_agent`, `claude_in_chrome`, `claude_design`, `claude_tag`, `chat_cowork_unified`, `claude_meetings`, and `science`. `claude_tag` is Claude Tag, the Claude product in Slack. `chat_cowork_unified` is Chat and Cowork unified, Cowork's features inside claude.ai chat: chat and Cowork usage by a member who has it turned on is reported under this value instead of `chat` or `cowork`. It is accepted as a filter only where Chat and Cowork unified is available. `claude_meetings` is work that Claude Meetings runs for the organization rather than for a user account. Some of that work is reported under `claude_code` instead, including work from before the organization's reports began to show `claude_meetings`. Other Claude Meetings usage, such as Claude using a member's connectors in a meeting, is reported as a member's own usage and not under `claude_meetings`. `science` is Claude Science. Use of the Claude Science plugin in chat and Cowork can be reported under `chat`, `cowork`, or `chat_cowork_unified` instead. `cc_security_autopatch` is work that Claude Security runs for the organization. Some unattributed usage is reported as "other".

  - `rbac_group_id: string or null`

    RBAC group (team) the usage is attributed to, in the public tagged `rbac_group_...` spelling — the same spelling the activity resources use for this key, so the same team has one id across resources and it round-trips as an `rbac_group_ids[]` filter value. Populated only when `rbac_group_id` is in `group_by[]`. Any-membership semantics: a user in several groups contributes their full usage to each of those groups' rows, so the named-group rows overlap and their sum can exceed the org total. A null value is the single unassigned row: users in no group on that (UTC) day. For the true org total, run the same query without `group_by[]`.

  - `service_tier: BetaAnalyticsServiceTier or null`

    Service tier the usage was served at. Populated only when `service_tier` is in `group_by[]`; null for usage with no service tier (for example, code execution).

    - `"batch"`

    - `"flex"`

    - `"flex_discount"`

    - `"priority"`

    - `"priority_on_demand"`

    - `"standard"`

  - `session_id: string or null`

    Claude Managed Agents session that incurred the usage. Populated only when `session_id` is in `group_by[]`; null for usage outside a managed session.

  - `slack_channel_id: string or null`

    Slack channel the usage originated from. Populated only when `slack_channel_id` is in `group_by[]`; null for usage outside Slack, for some Claude Tag usage that has no channel recorded, and for usage recorded before channel attribution was enabled.

  - `speed: BetaAnalyticsSpeed or null`

    Inference speed mode of the usage or cost: `fast` or `standard`. Null unless `speed` is in `group_by[]`.

    - `"fast"`

    - `"standard"`

  - `tags: map[map[string]] or null`

    The row's value for each tag in `group_by[]`, under its namespace, as in `{"claude_project": {"cost_code": "CC4410"}}`. A value is null for usage with no value for that key. Keys match ignoring case, so a row's key can differ in case from the key you sent. Under `claude_apps`, a value that isn't one of the key's values shows as `anthropic:unknown:<id>`, where `<id>` is the value's ID, or as `anthropic:unknown` if it has no ID. You can filter on these labels. Null unless a tag is in `group_by[]`.

  - `token_type: BetaAnalyticsTokenType or null`

    Token type when `cost_type` is `tokens`; null otherwise.

    - `"cache_creation.ephemeral_1h_input_tokens"`

    - `"cache_creation.ephemeral_5m_input_tokens"`

    - `"cache_read_input_tokens"`

    - `"output_tokens"`

    - `"uncached_input_tokens"`

  - `user_profile_id: string or null`

    User profile the usage was attributed to, as a tagged `uprof_` ID. Populated only when `user_profile_id` is in `group_by[]`; null for usage that named no profile.

  - `workspace_id: string or null`

    Workspace the usage occurred in, as a tagged workspace ID, including a Claude Platform organization's default workspace. Populated only when `workspace_id` is in `group_by[]`; null for usage in a Claude Enterprise organization's default workspace, which is its only workspace.

### Beta Analytics Cost Group By

- `BetaAnalyticsCostGroupBy = "actor" or "actor_type" or "agent_id" or 20 more`

  - `"actor"`

  - `"actor_type"`

  - `"agent_id"`

  - `"api_key_id"`

  - `"claude_project_id"`

  - `"claude_tag_category"`

  - `"claude_tag_user_id"`

  - `"context_window"`

  - `"cost_type"`

  - `"deployment_id"`

  - `"environment_id"`

  - `"inference_geo"`

  - `"model"`

  - `"organization_id"`

  - `"product"`

  - `"rbac_group_id"`

  - `"service_tier"`

  - `"session_id"`

  - `"slack_channel_id"`

  - `"speed"`

  - `"token_type"`

  - `"user_profile_id"`

  - `"workspace_id"`

### Beta Analytics Cost Item

- `BetaAnalyticsCostItem object`

  - `cost: BetaAnalyticsCostMetrics`

    Cost for this row.

    - `amount: string`

      Amount (post-discount, pre-credit) in fractional cents (minor units).

    - `currency: string`

      Currency code for the cost amount. Currently always `"USD"`.

      default: USD

    - `list_amount: string`

      List-price amount (pre-discount) in fractional cents.

    - `requests: number or null`

      Number of API requests in this row's scope. Null when `group_by` includes `cost_type` or `token_type` (the count has no per-component attribution; read it from the ungrouped response). For sandbox / code-execution events, this counts execution spans rather than HTTP requests (these rows surface with `product: null`).

  - `ending_at: string`

    End of the period this row covers (exclusive), as an RFC 3339 UTC timestamp: the end of the row's time bucket when a time-bucket width is set; otherwise the requested `ending_at` (or, when omitted, the earlier of now and `starting_at` plus 31 days) rounded down to the hour, because without a time bucket the report covers whole hours.

    format: date-time

  - `group: BetaAnalyticsCostGroup`

    The dimension values this row's cost is broken out by.

    - `actor: BetaAnalyticsActor or null`

      The identity the usage is attributed to: the user if one is attributed, else the service account, else the federated (cloud-platform) identity, else the API key. Populated only when `actor` is in `group_by[]`; null for usage with no attributable identity, and for users' and federated identities' usage when the reader is a member who can see only some workspaces. Distinct identities the server cannot render also read null, each as its own row.

      - `BetaAnalyticsReportUserActor object`

        - `type: "user_actor"`

          Actor type. Always `"user_actor"`.

        - `deleted: boolean`

          True when the account has been deleted, or when the user is no longer a member of the organization or its associated organizations (for example, their membership was removed or they were deprovisioned via your identity provider). `email_address` and `name` follow the rules described on those fields. The `user_id` is still populated for reconciliation.

        - `email_address: string or null`

          The user's current email address, including for most users who are no longer members of the organization. Null when the account has been deleted and for system-minted service accounts. Can also be withheld (null) for a user who is no longer a member.

        - `name: string or null`

          The user's current full name. `"Deleted User"` when the account has been deleted, or when the user is no longer a member and the organization hides removed users' names. Otherwise null when the user has not set one, or when `email_address` is withheld.

        - `user_id: string`

          Tagged user ID.

      - `BetaAnalyticsServiceAccountActor object`

        - `type: "service_account_actor"`

        - `service_account_id: string`

          Tagged service account ID.

      - `BetaAnalyticsFederatedActor object`

        - `type: "federated_actor"`

        - `provider: BetaAnalyticsFederatedActorProvider`

          The trusted provider that asserted the caller's identity.

          - `BetaAnalyticsFederatedActorAWSProvider object`

            - `type: "aws"`

            - `account_id: string`

              The AWS account the organization is bound to.

            - `signed_principal: string`

              The AWS-signed ARN of the IAM principal that made the requests.

          - `BetaAnalyticsFederatedActorAzureProvider object`

            - `type: "azure"`

            - `subscription_id: string`

              The Azure subscription the organization is bound to.

          - `BetaAnalyticsFederatedActorGCPProvider object`

            - `type: "gcp"`

            - `project_number: string`

              The Google Cloud project the organization is bound to.

          - `BetaAnalyticsFederatedActorOIDCProvider object`

            - `type: "oidc"`

            - `issuer: string or null`

              The federation issuer's URL.

        - `subject: string or null`

          The provider's identifier for the caller: on `aws`, the IAM principal ARN (one role is one actor across its sessions); on `gcp`, the caller's IAM principal identifier as Google Cloud reports it, such as `serviceAccount:<email>`, `user:<email>`, or a `principal://...` URI.

      - `BetaAnalyticsAPIActor object`

        - `type: "api_actor"`

        - `api_key_id: string`

          Tagged API key ID.

    - `actor_type: BetaAnalyticsActorType or null`

      Kind of identity the usage is attributed to; matches `actor.type` when `actor` is set. Populated only when `actor_type` is in `group_by[]`.

      - `"api_actor"`

      - `"federated_actor"`

      - `"service_account_actor"`

      - `"user_actor"`

    - `agent_id: string or null`

      Claude Managed Agents agent whose session incurred the usage. Populated only when `agent_id` is in `group_by[]`; null for usage outside a managed session.

    - `api_key_id: string or null`

      API key that authenticated the requests, as a tagged API key ID, whichever identity `actor` resolves to. Populated only when `api_key_id` is in `group_by[]`; null for usage not authenticated by an API key.

    - `claude_project_id: string or null`

      claude.ai Project the usage ran in, as its Project ID (for example `claude_proj_...` or `chan_...`), never the Project name. Claude Enterprise organizations only: where the organization can't use this dimension, a request that groups or filters by it gets a 400. Null unless `claude_project_id` is in `group_by[]`; also null for usage outside a Project, for products that do not record a Project, for most usage from before Project IDs were captured, and for some usage that had no Project assigned when it ran. Grouping by it cannot be combined with `group_by[]=rbac_group_id` or the `rbac_group_ids[]` filter. Grouped only by it, by Project tags, or by both (on `/cost`, `cost_type` and `token_type` don't count as other dimensions), the date range may span at most 3 days with `time_bucket_width` "1h" and at most 6 hours with "1m"; a parent organization's API key can group by it only with daily buckets or none, and can't group by a Project tag. Grouping by it or a Project tag with any other dimension needs daily buckets or none, an `ending_at`, and a date range of at most 3 days; a parent organization's API key can't group that way.

    - `claude_tag_category: BetaAnalyticsClaudeTagCategory or null`

      Claude Tag (Claude in Slack) spend category: `engaged` (a person addressed Claude in a channel or thread), `proactive` (Claude responded without being addressed), `scheduled` (a scheduled routine ran), `monitoring` (Claude watching a channel it was asked to monitor), or `dm` (direct messages with Claude). Populated only when `claude_tag_category` is in `group_by[]`; null for usage that is not Claude Tag. New categories may be added over time.

      - `"dm"`

      - `"engaged"`

      - `"monitoring"`

      - `"proactive"`

      - `"scheduled"`

    - `claude_tag_user_id: string or null`

      Slack user ID (for example `U0123ABCDEF`) of the member the Claude Tag (Claude in Slack) usage is attributed to, not a claude.ai user ID. Populated only when `claude_tag_user_id` is in `group_by[]`; null for usage that is not Claude Tag and for Claude Tag usage that is not attributed to a single user (for example `monitoring`, and `proactive` usage Claude initiated), so per-user rows can sum to less than the Claude Tag total. Cannot be combined with `group_by[]=rbac_group_id` or the `rbac_group_ids[]` filter.

    - `context_window: BetaAnalyticsContextWindow or null`

      Context-window pricing tier of the usage or cost. Null unless `context_window` is in `group_by[]`; it can also be null on grouped rows with no context-window tier, such as code execution.

      - `"0-200k"`

      - `"200k-1M"`

    - `cost_type: BetaAnalyticsGroupedCostType or null`

      Cost component breakdown; null when returning the combined total.

      - `"code_execution"`

      - `"session_usage"`

      - `"tokens"`

      - `"web_search"`

    - `deployment_id: string or null`

      Deployment that started the Claude Managed Agents session. Populated only when `deployment_id` is in `group_by[]`; null for usage outside a managed session and for sessions no deployment started.

    - `environment_id: string or null`

      Claude Managed Agents environment the session ran in. Populated only when `environment_id` is in `group_by[]`; null for usage outside a managed session.

    - `inference_geo: BetaAnalyticsUsageCostInferenceGeo or null`

      Inference region of the usage or cost. Null unless `inference_geo` is in `group_by[]`; it can also be null on grouped rows where the region is not set (the rows that `inference_geos[]=not_available` matches).

      - `"global"`

      - `"us"`

    - `model: string or null`

      Model that produced the usage or cost, as a model name in the form the `models[]` filter accepts (for example, `claude-opus-5-5`). Null unless `model` is in `group_by[]`; it can also be null on grouped rows whose usage or cost is not attributed to a specific model, such as code execution or some flat fees.

    - `organization_id: string or null`

      UUID of the child organization the usage belongs to, on a parent organization's report across its children. Null unless `organization_id` is in `group_by[]`.

    - `product: string or null`

      Product surface that produced the usage or cost. Null unless product is in `group_by[]`; it can also be null on grouped rows whose usage cannot be attributed to a known surface. Values include `chat`, `claude_code`, `cowork`, `office_agent`, `claude_in_chrome`, `claude_design`, `claude_tag`, `chat_cowork_unified`, `claude_meetings`, and `science`. `claude_tag` is Claude Tag, the Claude product in Slack. `chat_cowork_unified` is Chat and Cowork unified, Cowork's features inside claude.ai chat: chat and Cowork usage by a member who has it turned on is reported under this value instead of `chat` or `cowork`. It is accepted as a filter only where Chat and Cowork unified is available. `claude_meetings` is work that Claude Meetings runs for the organization rather than for a user account. Some of that work is reported under `claude_code` instead, including work from before the organization's reports began to show `claude_meetings`. Other Claude Meetings usage, such as Claude using a member's connectors in a meeting, is reported as a member's own usage and not under `claude_meetings`. `science` is Claude Science. Use of the Claude Science plugin in chat and Cowork can be reported under `chat`, `cowork`, or `chat_cowork_unified` instead. `cc_security_autopatch` is work that Claude Security runs for the organization. Some unattributed usage is reported as "other".

    - `rbac_group_id: string or null`

      RBAC group (team) the usage is attributed to, in the public tagged `rbac_group_...` spelling — the same spelling the activity resources use for this key, so the same team has one id across resources and it round-trips as an `rbac_group_ids[]` filter value. Populated only when `rbac_group_id` is in `group_by[]`. Any-membership semantics: a user in several groups contributes their full usage to each of those groups' rows, so the named-group rows overlap and their sum can exceed the org total. A null value is the single unassigned row: users in no group on that (UTC) day. For the true org total, run the same query without `group_by[]`.

    - `service_tier: BetaAnalyticsServiceTier or null`

      Service tier the usage was served at. Populated only when `service_tier` is in `group_by[]`; null for usage with no service tier (for example, code execution).

      - `"batch"`

      - `"flex"`

      - `"flex_discount"`

      - `"priority"`

      - `"priority_on_demand"`

      - `"standard"`

    - `session_id: string or null`

      Claude Managed Agents session that incurred the usage. Populated only when `session_id` is in `group_by[]`; null for usage outside a managed session.

    - `slack_channel_id: string or null`

      Slack channel the usage originated from. Populated only when `slack_channel_id` is in `group_by[]`; null for usage outside Slack, for some Claude Tag usage that has no channel recorded, and for usage recorded before channel attribution was enabled.

    - `speed: BetaAnalyticsSpeed or null`

      Inference speed mode of the usage or cost: `fast` or `standard`. Null unless `speed` is in `group_by[]`.

      - `"fast"`

      - `"standard"`

    - `tags: map[map[string]] or null`

      The row's value for each tag in `group_by[]`, under its namespace, as in `{"claude_project": {"cost_code": "CC4410"}}`. A value is null for usage with no value for that key. Keys match ignoring case, so a row's key can differ in case from the key you sent. Under `claude_apps`, a value that isn't one of the key's values shows as `anthropic:unknown:<id>`, where `<id>` is the value's ID, or as `anthropic:unknown` if it has no ID. You can filter on these labels. Null unless a tag is in `group_by[]`.

    - `token_type: BetaAnalyticsTokenType or null`

      Token type when `cost_type` is `tokens`; null otherwise.

      - `"cache_creation.ephemeral_1h_input_tokens"`

      - `"cache_creation.ephemeral_5m_input_tokens"`

      - `"cache_read_input_tokens"`

      - `"output_tokens"`

      - `"uncached_input_tokens"`

    - `user_profile_id: string or null`

      User profile the usage was attributed to, as a tagged `uprof_` ID. Populated only when `user_profile_id` is in `group_by[]`; null for usage that named no profile.

    - `workspace_id: string or null`

      Workspace the usage occurred in, as a tagged workspace ID, including a Claude Platform organization's default workspace. Populated only when `workspace_id` is in `group_by[]`; null for usage in a Claude Enterprise organization's default workspace, which is its only workspace.

  - `starting_at: string`

    Start of the period this row covers (inclusive), as an RFC 3339 UTC timestamp: the start of the row's time bucket when a time-bucket width is set, otherwise the requested `starting_at` rounded down to the hour.

    format: date-time

### Beta Analytics Cost Metrics

- `BetaAnalyticsCostMetrics object`

  The cost of one row.

  - `amount: string`

    Amount (post-discount, pre-credit) in fractional cents (minor units).

  - `currency: string`

    Currency code for the cost amount. Currently always `"USD"`.

    default: USD

  - `list_amount: string`

    List-price amount (pre-discount) in fractional cents.

  - `requests: number or null`

    Number of API requests in this row's scope. Null when `group_by` includes `cost_type` or `token_type` (the count has no per-component attribution; read it from the ungrouped response). For sandbox / code-execution events, this counts execution spans rather than HTTP requests (these rows surface with `product: null`).

### Beta Analytics Cost Order By

- `BetaAnalyticsCostOrderBy = "amount" or "list_amount" or "time"`

  - `"amount"`

  - `"list_amount"`

  - `"time"`