---
title: Cost Report
url: https://platform.claude.com/docs/en/api/beta/organization/cost_report
---

# Cost Report

## Get Cost Report

**GET** `/v1/organizations/cost_report`

[Legacy] Get a report of your organization's Claude API costs in USD, aggregated into daily buckets.

This endpoint is part of the legacy Usage and Cost API. For new integrations, use [`GET /v1/organizations/analytics/cost`](https://platform.claude.com/docs/en/api/beta/organization/analytics/cost/list?sdk=http) in the Usage and Cost Analytics API instead. To move an existing integration, see [Migrate from the Usage and Cost API](https://platform.claude.com/docs/en/manage-claude/usage-cost-analytics-api?sdk=http#migrate-from-usage-cost-api).

### Query parameters

- `starting_at: string`

  Time buckets that start on or after this RFC 3339 timestamp will be returned.
  Each time bucket will be snapped to the start of the minute/hour/day in UTC.

  format: date-time

- `bucket_width: optional "1d"`

  Time granularity of the response data.

  default: 1d

- `ending_at: optional string`

  Time buckets that end before this RFC 3339 timestamp will be returned.

  format: date-time

- `"group_by[]": optional array of "description" or "workspace_id"`

  Group by any subset of the available options.

  - `"description"`

  - `"workspace_id"`

- `limit: optional number`

  Maximum number of time buckets to return in the response.

  default: 7, minimum: 1, maximum: 31

- `page: optional string`

  Optionally set to the `next_page` token from the previous response.

### Headers

- `"anthropic-version": optional string`

  The version of the Claude API you want to use.

  Read more about versioning and our version history [here](https://platform.claude.com/docs/en/api/versioning?sdk=http).

- `"anthropic-beta": optional array of AnthropicBeta`

  Optional header to specify the beta version(s) you want to use.

  - `string`

  - `"computer-use-2024-10-22"`

  - `"computer-use-2025-01-24"`

  - `"output-128k-2025-02-19"`

  - `"mcp-client-2025-04-04"`

  - `"mcp-client-2025-11-20"`

  - `"dev-full-thinking-2025-05-14"`

  - `"interleaved-thinking-2025-05-14"`

  - `"code-execution-2025-05-22"`

  - `"context-1m-2025-08-07"`

  - `"context-management-2025-06-27"`

  - `"model-context-window-exceeded-2025-08-26"`

  - `"fast-mode-2026-02-01"`

  - `"output-300k-2026-03-24"`

  - `"user-profiles-2026-03-24"`

  - `"user-profiles-2026-08-18"`

  - `"user-profiles-2026-09-04"`

  - `"advisor-tool-2026-03-01"`

  - `"managed-agents-2026-04-01"`

  - `"dreaming-2026-04-21"`

  - `"thinking-token-count-2026-05-13"`

  - `"server-side-fallback-2026-06-01"`

  - `"server-side-fallback-2026-07-01"`

  - `"fallback-credit-2026-06-01"`

  - `"fallback-credit-2026-07-01"`

  - `"agent-memory-2026-07-22"`

  - `"mid-conversation-tool-changes-2026-07-01"`

  - `"compact-2026-01-12"`

  - `"computer-use-2025-11-24"`

  - `"mcp-tunnels-2026-06-22"`

  - `"structured-outputs-2025-11-13"`

  - `"task-budgets-2026-03-13"`

  - `"thinking-display-updates-2026-08-18"`

  - `"mid-conversation-output-config-2026-07-01"`

  - `"thinking-binding-controls-2026-08-01"`

  - `"mid-conversation-system-clear-at-2026-08-21"`

  - `"compact-2026-09-04"`

  - `"inline-tools-2026-09-15"`

  - `"mcp-client-2026-09-15"`

  - `"ce-plugins-2026-09-01"`

  - `"spend-limit-reads-2026-09-26"`

  - `"telemetry-destinations-2026-08-11"`

  - `"webhooks-2026-10-07"`

  - `"admin-user-sign-out-2026-10-08"`

  - `"message-threads-2026-08-12"`

  - `"analytics-usage-cost-2026-08-24"`

  - `"experimental-claude-tag-2026-10-21"`

  - `"admin-ip-allowlist-2026-10-22"`

  - `"ce-claude-code-managed-settings-2026-10-06"`

  - `"ce-connectors-2026-09-16"`

  - `"ce-project-tags-2026-10-09"`

  - `"efs-2026-10-01"`

  - `"google-managed-data-controls-2026-09-01"`

  - `"mcp-client-2026-11-21"`

  - `"platform-efs-attestation-2026-11-05"`

  - `"resumption-2026-10-08"`

  - `"thinking-display-titles-2026-12-01"`

  - `"user-profiles-billing-2026-10-01"`

### Returns

- `BetaCostReport object`

  - `data: array of object`

    List of time buckets for this page, oldest first: one per `bucket_width` interval, including intervals with no costs (their `results` list is empty). A page holds at most `limit` buckets.

    - `ending_at: string`

      End of the time bucket (exclusive) in RFC 3339 format.

      format: date-time

    - `results: array of object`

      List of cost items for this time bucket. There may be multiple items if one or more `group_by[]` parameters are specified.

      - `amount: string`

        Cost amount in lowest currency units (e.g. cents) as a decimal string. For example, `"123.45"` in `"USD"` represents `$1.23`.

      - `context_window: BetaAnalyticsContextWindow or null`

        Input context window used. `null` if not grouping by description or for non-token costs.

        - `"0-200k"`

        - `"200k-1M"`

      - `cost_type: "code_execution" or "session_usage" or "tokens" or "web_search" or null`

        Type of cost. `null` if not grouping by description.

        - `"code_execution"`

        - `"session_usage"`

        - `"tokens"`

        - `"web_search"`

      - `currency: string`

        Currency code for the cost amount. Currently always `"USD"`.

      - `description: string or null`

        Description of the cost item. `null` if not grouping by description.

      - `inference_geo: BetaAnalyticsInferenceGeoFilter or null`

        Inference geo used matching requests' `inference_geo` parameter if set, otherwise the workspace's `default_inference_geo`.
        For models that do not support specifying `inference_geo` the value is `"not_available"`. Always `null` if not grouping by inference geo.

        - `"global"`

        - `"not_available"`

        - `"us"`

      - `model: string or null`

        Model name used. `null` if not grouping by description, for non-token costs, or for token costs with no model ID.

      - `service_tier: "batch" or "standard" or null`

        Service tier used. `null` if not grouping by description or for non-token costs.

        - `"batch"`

        - `"standard"`

      - `speed: "standard" or "fast" or null`

        Speed used. `null` if not grouping by description, or for non-token costs.

        - `"standard"`

        - `"fast"`

      - `token_type: BetaAnalyticsTokenType or null`

        Type of token. `null` if not grouping by description or for non-token costs.

        - `"cache_creation.ephemeral_1h_input_tokens"`

        - `"cache_creation.ephemeral_5m_input_tokens"`

        - `"cache_read_input_tokens"`

        - `"output_tokens"`

        - `"uncached_input_tokens"`

      - `workspace_id: string or null`

        ID of the Workspace this cost is associated with. `null` if not grouping by workspace or for the default workspace.

    - `starting_at: string`

      Start of the time bucket (inclusive) in RFC 3339 format.

      format: date-time

  - `has_more: boolean`

    Indicates if there are more results.

  - `next_page: string or null`

    Opaque cursor for the next page, or `null` when `has_more` is false. Pass it as the `page` parameter in the next request.

### Errors

Any method can also return the general [HTTP errors](https://platform.claude.com/docs/en/api/errors?sdk=http).

Each code below is the value of `error.details.error_code` in the response body.

- `report_page_too_large` (HTTP status 400)

  The requested page of the report has more usage than one page can hold. Send a lower `limit` and page through the rest.

- `too_many_report_groups` (HTTP status 400)

  A day in the report has usage in more groups than the report can return. The error message names the endpoint to use instead.

### Example

```bash
curl -G https://api.anthropic.com/v1/organizations/cost_report \
    -H 'anthropic-version: 2026-10-21' \
    -H "Authorization: Bearer $ANTHROPIC_API_KEY" \
    -d 'starting_at=2024-10-30T23:58:27.427722Z'
```

#### Response (200)

```json
{
  "data": [
    {
      "ending_at": "2025-08-02T00:00:00Z",
      "results": [
        {
          "amount": "123.78912",
          "context_window": "0-200k",
          "cost_type": "tokens",
          "currency": "USD",
          "description": "Claude Opus 5.5 Usage - Input Tokens",
          "inference_geo": "global",
          "model": "claude-opus-5-5",
          "service_tier": "standard",
          "speed": "standard",
          "token_type": "cache_creation.ephemeral_1h_input_tokens",
          "workspace_id": "wrkspc_01AbCdEfGhJkLmNpQrStUvWx"
        }
      ],
      "starting_at": "2025-08-01T00:00:00Z"
    }
  ],
  "has_more": true,
  "next_page": "page_MjAyNS0wNS0xNFQwMDowMDowMFo="
}
```

## Domain types

### Beta Cost Report

- `BetaCostReport object`

  - `data: array of object`

    List of time buckets for this page, oldest first: one per `bucket_width` interval, including intervals with no costs (their `results` list is empty). A page holds at most `limit` buckets.

    - `ending_at: string`

      End of the time bucket (exclusive) in RFC 3339 format.

      format: date-time

    - `results: array of object`

      List of cost items for this time bucket. There may be multiple items if one or more `group_by[]` parameters are specified.

      - `amount: string`

        Cost amount in lowest currency units (e.g. cents) as a decimal string. For example, `"123.45"` in `"USD"` represents `$1.23`.

      - `context_window: BetaAnalyticsContextWindow or null`

        Input context window used. `null` if not grouping by description or for non-token costs.

        - `"0-200k"`

        - `"200k-1M"`

      - `cost_type: "code_execution" or "session_usage" or "tokens" or "web_search" or null`

        Type of cost. `null` if not grouping by description.

        - `"code_execution"`

        - `"session_usage"`

        - `"tokens"`

        - `"web_search"`

      - `currency: string`

        Currency code for the cost amount. Currently always `"USD"`.

      - `description: string or null`

        Description of the cost item. `null` if not grouping by description.

      - `inference_geo: BetaAnalyticsInferenceGeoFilter or null`

        Inference geo used matching requests' `inference_geo` parameter if set, otherwise the workspace's `default_inference_geo`.
        For models that do not support specifying `inference_geo` the value is `"not_available"`. Always `null` if not grouping by inference geo.

        - `"global"`

        - `"not_available"`

        - `"us"`

      - `model: string or null`

        Model name used. `null` if not grouping by description, for non-token costs, or for token costs with no model ID.

      - `service_tier: "batch" or "standard" or null`

        Service tier used. `null` if not grouping by description or for non-token costs.

        - `"batch"`

        - `"standard"`

      - `speed: "standard" or "fast" or null`

        Speed used. `null` if not grouping by description, or for non-token costs.

        - `"standard"`

        - `"fast"`

      - `token_type: BetaAnalyticsTokenType or null`

        Type of token. `null` if not grouping by description or for non-token costs.

        - `"cache_creation.ephemeral_1h_input_tokens"`

        - `"cache_creation.ephemeral_5m_input_tokens"`

        - `"cache_read_input_tokens"`

        - `"output_tokens"`

        - `"uncached_input_tokens"`

      - `workspace_id: string or null`

        ID of the Workspace this cost is associated with. `null` if not grouping by workspace or for the default workspace.

    - `starting_at: string`

      Start of the time bucket (inclusive) in RFC 3339 format.

      format: date-time

  - `has_more: boolean`

    Indicates if there are more results.

  - `next_page: string or null`

    Opaque cursor for the next page, or `null` when `has_more` is false. Pass it as the `page` parameter in the next request.