---
title: Cost Report
url: https://platform.claude.com/docs/en/api/beta/organization/analytics/cost_report
---

# Cost Report

## Get Cost Over Time

**GET** `/v1/organizations/analytics/cost_report`

[Legacy] Get cost in USD over time across a date range.

Returns cost bucketed by minute, hour, or day, optionally broken down by one or more `group_by[]` dimensions, such as model or cost type. Available to organizations on a Claude Enterprise plan. Requires an API key with the `read:analytics` scope.

This endpoint is one of the legacy Claude Enterprise usage and cost reports. For new integrations, use [`GET /v1/organizations/analytics/cost`](https://platform.claude.com/docs/en/api/beta/organization/analytics/cost/list?sdk=http) in the Usage and Cost Analytics API instead. To move an existing integration, see [Migrate from the Claude Enterprise usage and cost reports](https://platform.claude.com/docs/en/manage-claude/usage-cost-analytics-api?sdk=http#migrate-from-enterprise-analytics-reports).

### Query parameters

- `starting_at: string`

  Start of range, inclusive. RFC 3339 tz-aware. Must be no earlier than 2026-01-01T00:00:00Z and, on the first page, on a UTC day no more than 456 days before the current UTC day.

  format: date-time

- `bucket_width: optional "1d" or "1h" or "1m"`

  Time bucket granularity.

  default: 1d

  - `"1d"`

  - `"1h"`

  - `"1m"`

- `"claude_tag_categories[]": optional array of BetaAnalyticsClaudeTagCategory`

  Filter to Claude Tag (Claude in Slack) usage in specific spend categories. Usage with no category never matches. Use `group_by[]=claude_tag_category` to break out per-category values.

  maxItems: 100

  - `"dm"`

  - `"engaged"`

  - `"monitoring"`

  - `"proactive"`

  - `"scheduled"`

- `"claude_tag_user_ids[]": optional array of string`

  Filter to Claude Tag (Claude in Slack) usage attributed to specific Slack users, by Slack user ID (for example `U0123ABCDEF`), not claude.ai user ID. Usage that is not Claude Tag, and Claude Tag usage not attributed to a single user, never matches. Use `group_by[]=claude_tag_user_id` to break out per-user values.

  maxItems: 100

- `"context_windows[]": optional array of BetaAnalyticsContextWindow`

  Filter to specific context-window pricing tiers. Use `group_by[]=context_window` to break out per-tier values.

  maxItems: 100

  - `"0-200k"`

  - `"200k-1M"`

- `ending_at: optional string`

  End of range, exclusive. When omitted, defaults to the earlier of now and `starting_at` + 31 days. The range may span at most 31 days. A `starting_at` or `ending_at` in the last second of a minute, such as 23:59:59, counts as the start of the next minute.

  format: date-time

- `"group_by[]": optional array of "claude_tag_category" or "claude_tag_user_id" or "context_window" or 8 more`

  Dimensions to break each time bucket out by. Defaults to no grouping (one total per bucket). Each bucket reports at most its top 100 groups; a group beyond that cap has no row in that bucket (there is no remainder row), so grouped buckets are not exhaustive when a dimension has more than 100 distinct values.

  maxItems: 100

  - `"claude_tag_category"`

  - `"claude_tag_user_id"`

  - `"context_window"`

  - `"cost_type"`

  - `"inference_geo"`

  - `"model"`

  - `"product"`

  - `"rbac_group_id"`

  - `"slack_channel_id"`

  - `"speed"`

  - `"token_type"`

- `"inference_geos[]": optional array of BetaAnalyticsInferenceGeoFilter`

  Filter to specific inference regions. `not_available` matches rows where the region is unset. Use `group_by[]=inference_geo` to break out per-region values.

  maxItems: 100

  - `"global"`

  - `"not_available"`

  - `"us"`

- `limit: optional number`

  Maximum number of time buckets per page. Defaults and caps vary by `bucket_width` (`1d`: default 7, max 31; `1h`: default 24, max 168; `1m`: default 60, max 256).

  minimum: 1

- `"models[]": optional array of string`

  Models to include. Defaults to all models. Use `group_by[]=model` to break out per-model values.

  maxItems: 100

- `page: optional string`

  Opaque cursor from a previous response's `next_page` field.

- `"products[]": optional array of BetaAnalyticsProductFilter`

  Product surfaces to include. Defaults to all products. Use `group_by[]=product` to break out per-product values.

  maxItems: 100

  - `"chat"`

  - `"chat_cowork_unified"`

  - `"claude-tag"`

  - `"claude_code"`

  - `"claude_design"`

  - `"claude_in_chrome"`

  - `"claude_meetings"`

  - `"cowork"`

  - `"office_agent"`

  - `"science"`

- `"rbac_group_ids[]": optional array of string`

  Filter to usage attributed to specific RBAC groups. Accepts tagged RBAC group IDs (`rbac_group_...`) or bare group UUIDs. A row matches when the user belonged to any of the listed groups on the (UTC) day the usage occurred; usage with no group attribution never matches.

  maxItems: 100

- `"slack_channel_ids[]": optional array of string`

  Filter to usage originating from specific Slack channels. Use `group_by[]=slack_channel_id` to break out per-channel values.

  maxItems: 100

- `"speeds[]": optional array of "fast" or "standard"`

  Filter to fast or standard inference mode. Use `group_by[]=speed` to break out per-mode values.

  maxItems: 100

  - `"fast"`

  - `"standard"`

- `"user_ids[]": optional array of string`

  Filter to specific users by tagged user ID.

  maxItems: 100

### Headers

- `"anthropic-version": optional string`

  The version of the Claude API you want to use.

  Read more about versioning and our version history [here](https://platform.claude.com/docs/en/api/versioning?sdk=http).

### Returns

- `data: array of BetaAnalyticsCostReportTimeBucket`

  Time buckets for this page, oldest first: one per `bucket_width` interval, including intervals with no data (their `results` list is empty). A page holds at most `limit` buckets.

  - `ending_at: string`

    End of the time bucket (exclusive) in RFC 3339 format.

    format: date-time

  - `results: array of BetaAnalyticsCostBucketedResult`

    Rows for this time bucket. Empty when the bucket has no data; otherwise a single combined row when `group_by[]` is omitted, or one row per group (subject to the per-bucket group cap described on the `group_by[]` parameter).

    - `amount: string`

      Amount (post-discount, pre-credit) in fractional cents.

    - `claude_tag_category: BetaAnalyticsClaudeTagCategory or null`

      Claude Tag (Claude in Slack) spend category: `engaged` (a person addressed Claude in a channel or thread), `proactive` (Claude responded without being addressed), `scheduled` (a scheduled routine ran), `monitoring` (Claude watching a channel it was asked to monitor), or `dm` (direct messages with Claude). Populated only when `claude_tag_category` is in `group_by[]`; null for usage that is not Claude Tag. New categories may be added over time.

      - `"dm"`

      - `"engaged"`

      - `"monitoring"`

      - `"proactive"`

      - `"scheduled"`

    - `claude_tag_user_id: string or null`

      Slack user ID (for example `U0123ABCDEF`) of the member the Claude Tag (Claude in Slack) usage is attributed to, not a claude.ai user ID. Populated only when `claude_tag_user_id` is in `group_by[]`; null for usage that is not Claude Tag and for Claude Tag usage that is not attributed to a single user (for example `monitoring`, and `proactive` usage Claude initiated), so per-user rows can sum to less than the Claude Tag total. Cannot be combined with `group_by[]=rbac_group_id` or the `rbac_group_ids[]` filter.

    - `context_window: BetaAnalyticsContextWindow or null`

      Context-window pricing tier of the usage or cost. Null unless `context_window` is in `group_by[]`; it can also be null on grouped rows with no context-window tier, such as code execution.

      - `"0-200k"`

      - `"200k-1M"`

    - `cost_type: BetaAnalyticsCostType or null`

      Cost component when `group_by[]=cost_type`; null otherwise (amount is the combined total).

      - `"code_execution"`

      - `"tokens"`

      - `"web_search"`

    - `currency: string`

      Currency code for the cost amount. Currently always `"USD"`.

      default: USD

    - `inference_geo: "global" or "us" or null`

      Inference region of the usage or cost. Null unless `inference_geo` is in `group_by[]`; it can also be null on grouped rows where the region is not set (the rows that `inference_geos[]=not_available` matches).

      - `"global"`

      - `"us"`

    - `list_amount: string`

      List-price amount (pre-discount) in fractional cents.

    - `model: string or null`

      Model that produced the usage or cost, as a model name in the form the `models[]` filter accepts (for example, `claude-opus-5-5`). Null unless `model` is in `group_by[]`; it can also be null on grouped rows whose usage or cost is not attributed to a specific model, such as code execution or some flat fees.

    - `product: string or null`

      Product surface that produced the usage or cost. Null unless product is in `group_by[]`; it can also be null on grouped rows whose usage cannot be attributed to a known surface. Values include `chat`, `claude_code`, `cowork`, `office_agent`, `claude_in_chrome`, `claude_design`, `claude-tag`, `chat_cowork_unified`, `claude_meetings`, and `science`. `claude-tag` is Claude Tag, the Claude product in Slack. `chat_cowork_unified` is Chat and Cowork unified, Cowork's features inside claude.ai chat: chat and Cowork usage by a member who has it turned on is reported under this value instead of `chat` or `cowork`. It is accepted as a filter only where Chat and Cowork unified is available. `claude_meetings` is work that Claude Meetings runs for the organization rather than for a user account. Some of that work is reported under `claude_code` instead, including work from before the organization's reports began to show `claude_meetings`. Other Claude Meetings usage, such as Claude using a member's connectors in a meeting, is reported as a member's own usage and not under `claude_meetings`. `science` is Claude Science. Use of the Claude Science plugin in chat and Cowork can be reported under `chat`, `cowork`, or `chat_cowork_unified` instead. `cc_security_autopatch` is work that Claude Security runs for the organization. Some unattributed usage is reported as "other".

    - `rbac_group_id: string or null`

      RBAC group (team) the usage is attributed to, in the public tagged `rbac_group_...` spelling — the same spelling the activity resources use for this key, so the same team has one id across resources and it round-trips as an `rbac_group_ids[]` filter value. Populated only when `rbac_group_id` is in `group_by[]`. Any-membership semantics: a user in several groups contributes their full usage to each of those groups' rows, so the named-group rows overlap and their sum can exceed the org total. A null value is the single unassigned row: users in no group on that (UTC) day. For the true org total, run the same query without `group_by[]`.

    - `requests: number or null`

      Number of API requests in this row's scope. Null when `group_by` includes `cost_type` or `token_type` (the count has no per-component attribution; read it from the ungrouped response). For sandbox / code-execution events, this counts execution spans rather than HTTP requests (these rows surface with `product: null`).

    - `slack_channel_id: string or null`

      Slack channel the usage originated from. Populated only when `slack_channel_id` is in `group_by[]`; null for usage outside Slack, for some Claude Tag usage that has no channel recorded, and for usage recorded before channel attribution was enabled.

    - `speed: "fast" or "standard" or null`

      Inference speed mode of the usage or cost: `fast` or `standard`. Null unless `speed` is in `group_by[]`.

      - `"fast"`

      - `"standard"`

    - `token_type: BetaAnalyticsTokenType or null`

      Token type when `group_by[]=token_type` and `cost_type=tokens`; null otherwise.

      - `"cache_creation.ephemeral_1h_input_tokens"`

      - `"cache_creation.ephemeral_5m_input_tokens"`

      - `"cache_read_input_tokens"`

      - `"output_tokens"`

      - `"uncached_input_tokens"`

  - `starting_at: string`

    Start of the time bucket (inclusive) in RFC 3339 format.

    format: date-time

- `data_refreshed_at: string or null`

  RFC 3339 timestamp of the newest data refresh this request reads, determined when the first page is served. Later pages return the same value unless the first page returned null. Null when no export yet covers any part of the requested range, in which case every bucket's `results` list is empty. Buckets beyond this watermark are incomplete; for stable results, set `ending_at` to this value or earlier. Data is typically refreshed every 4 hours. Values can be revised as late events arrive and reconciliation runs, until about 7 days after the end of the calendar month the usage falls in; for example, values for October 1 can change until about November 7.

  format: date-time

- `has_more: boolean`

  Whether another page is available. When true, pass `next_page` as the `page` parameter to fetch it.

- `next_page: string or null`

  Opaque cursor for the next page, or null when `has_more` is false. Pass it as the `page` parameter, keeping the other parameters unchanged. A cursor can expire after the underlying data refreshes; the request then returns HTTP 410 and pagination must restart from the first page.

- `organization_id: string`

  ID of the Organization.

### Example

```bash
curl -G https://api.anthropic.com/v1/organizations/analytics/cost_report \
    -H 'anthropic-version: 2026-10-21' \
    -H "Authorization: Bearer $ANTHROPIC_API_KEY" \
    -d 'starting_at=2026-09-01T00:00:00Z'
```

#### Response (200)

```json
{
  "data": [
    {
      "ending_at": "2019-12-27T18:11:19.117Z",
      "results": [
        {
          "amount": "amount",
          "claude_tag_category": "dm",
          "claude_tag_user_id": "U0123ABCDEF",
          "context_window": "0-200k",
          "cost_type": "code_execution",
          "currency": "USD",
          "inference_geo": "global",
          "list_amount": "list_amount",
          "model": "claude-opus-5-5",
          "product": "chat",
          "rbac_group_id": "rbac_group_012rppKaSVsmTo6NqRDXQXNF",
          "requests": 0,
          "slack_channel_id": "C0123ABCDEF",
          "speed": "fast",
          "token_type": "cache_creation.ephemeral_1h_input_tokens"
        }
      ],
      "starting_at": "2019-12-27T18:11:19.117Z"
    }
  ],
  "data_refreshed_at": "2019-12-27T18:11:19.117Z",
  "has_more": true,
  "next_page": "next_page",
  "organization_id": "org_013FP9SaFPBg7Kw7fetjn6cF"
}
```