---
title: Count tokens in a Message
url: https://platform.claude.com/docs/en/api/beta/messages/count_tokens
---

# Count tokens in a Message

**POST** `/v1/messages/count_tokens`

Count the number of tokens in a Message.

The Token Count API can be used to count the number of tokens in a Message, including tools, images, and documents, without creating it.

Learn more about token counting in our [user guide](https://platform.claude.com/docs/en/build-with-claude/token-counting?sdk=http)

## Headers

- `"anthropic-version": optional string`

  The version of the Claude API you want to use.

  Read more about versioning and our version history [here](https://platform.claude.com/docs/en/api/versioning?sdk=http).

- `"anthropic-beta": optional array of AnthropicBeta`

  Optional header to specify the beta version(s) you want to use.

  - `string`

  - `"computer-use-2024-10-22"`

  - `"computer-use-2025-01-24"`

  - `"output-128k-2025-02-19"`

  - `"mcp-client-2025-04-04"`

  - `"mcp-client-2025-11-20"`

  - `"dev-full-thinking-2025-05-14"`

  - `"interleaved-thinking-2025-05-14"`

  - `"code-execution-2025-05-22"`

  - `"context-1m-2025-08-07"`

  - `"context-management-2025-06-27"`

  - `"model-context-window-exceeded-2025-08-26"`

  - `"fast-mode-2026-02-01"`

  - `"output-300k-2026-03-24"`

  - `"user-profiles-2026-03-24"`

  - `"user-profiles-2026-08-18"`

  - `"user-profiles-2026-09-04"`

  - `"advisor-tool-2026-03-01"`

  - `"managed-agents-2026-04-01"`

  - `"dreaming-2026-04-21"`

  - `"thinking-token-count-2026-05-13"`

  - `"server-side-fallback-2026-06-01"`

  - `"server-side-fallback-2026-07-01"`

  - `"fallback-credit-2026-06-01"`

  - `"fallback-credit-2026-07-01"`

  - `"agent-memory-2026-07-22"`

  - `"mid-conversation-tool-changes-2026-07-01"`

  - `"compact-2026-01-12"`

  - `"computer-use-2025-11-24"`

  - `"mcp-tunnels-2026-06-22"`

  - `"structured-outputs-2025-11-13"`

  - `"task-budgets-2026-03-13"`

  - `"thinking-display-updates-2026-08-18"`

  - `"mid-conversation-output-config-2026-07-01"`

  - `"thinking-binding-controls-2026-08-01"`

  - `"mid-conversation-system-clear-at-2026-08-21"`

  - `"compact-2026-09-04"`

  - `"inline-tools-2026-09-15"`

  - `"mcp-client-2026-09-15"`

  - `"ce-plugins-2026-09-01"`

  - `"spend-limit-reads-2026-09-26"`

  - `"telemetry-destinations-2026-08-11"`

  - `"webhooks-2026-10-07"`

  - `"admin-user-sign-out-2026-10-08"`

  - `"message-threads-2026-08-12"`

  - `"analytics-usage-cost-2026-08-24"`

  - `"experimental-claude-tag-2026-10-21"`

  - `"admin-ip-allowlist-2026-10-22"`

  - `"ce-claude-code-managed-settings-2026-10-06"`

  - `"ce-connectors-2026-09-16"`

  - `"ce-project-tags-2026-10-09"`

  - `"efs-2026-10-01"`

  - `"google-managed-data-controls-2026-09-01"`

  - `"mcp-client-2026-11-21"`

  - `"platform-efs-attestation-2026-11-05"`

  - `"resumption-2026-10-08"`

  - `"thinking-display-titles-2026-12-01"`

  - `"user-profiles-billing-2026-10-01"`

- `"anthropic-user-profile-id": optional string`

  The user profile ID to attribute this request to. Use when acting on behalf of a party other than your organization.

- `"anthropic-workspace-id": optional string`

  Optional header to select the Workspace for this request. The value is a Workspace ID (for example, `wrkspc_011CZkZaBF1tNoB5wlCeusgy`).

  Only needed for credentials that can act on more than one Workspace. A credential that belongs to a specific Workspace may omit it; if sent, it must match that Workspace.

## Body parameters

- `messages: array of BetaMessageParam`

  Input messages.

  Our models are trained to operate on alternating `user` and `assistant` conversational turns. When creating a new `Message`, you specify the prior conversational turns with the `messages` parameter, and the model then generates the next `Message` in the conversation. Consecutive `user` or `assistant` turns in your request will be combined into a single turn.

  Each input message must be an object with a `role` and `content`. You can specify a single `user`-role message, or you can include multiple `user` and `assistant` messages.

  If the final message uses the `assistant` role, the response content will continue immediately from the content in that message. This can be used to constrain part of the model's response. This is called prefill. On models that don't support prefill, creating a message that ends with a partial `assistant` response returns a 400 error. See [Prefill not supported](https://platform.claude.com/docs/en/api/errors?sdk=http#prefill-not-supported).

  Example with a single `user` message:

  ```json
  [{"role": "user", "content": "Hello, Claude"}]
  ```

  Example with multiple conversational turns:

  ```json
  [
    {"role": "user", "content": "Hello there."},
    {"role": "assistant", "content": "Hi, I'm Claude. How can I help you?"},
    {"role": "user", "content": "Can you explain LLMs in plain English?"},
  ]
  ```

  Example with a partially-filled response from Claude, for models that support prefill:

  ```json
  [
    {"role": "user", "content": "What's the Greek name for Sun? (A) Sol (B) Helios (C) Sun"},
    {"role": "assistant", "content": "The best answer is ("},
  ]
  ```

  Each input message `content` may be either a single `string` or an array of content blocks, where each block has a specific `type`. Using a `string` for `content` is shorthand for an array of one content block of type `"text"`. The following input messages are equivalent:

  ```json
  {"role": "user", "content": "Hello, Claude"}
  ```

  ```json
  {"role": "user", "content": [{"type": "text", "text": "Hello, Claude"}]}
  ```

  See [input examples](https://platform.claude.com/docs/en/build-with-claude/working-with-messages?sdk=http).

  Note that if you want to include a [system prompt](https://platform.claude.com/docs/en/build-with-claude/prompt-engineering/claude-prompting-best-practices?sdk=http#give-claude-a-role), you can use the top-level `system` parameter.

  There is a limit of 100,000 messages in a single request.

  - `BetaUserMessageParam object`

    - `content: BetaMessageContentParam`

      - `string`

      - `array of BetaContentBlockParam`

        - `BetaTextBlockParam object`

          - `type: "text"`

          - `text: string`

            minLength: 1

          - `cache_control: optional BetaCacheControlEphemeral or null`

            Create a cache control breakpoint at this content block.

            - `type: "ephemeral"`

            - `ttl: optional "5m" or "1h"`

              The time-to-live for the cache control breakpoint.

              This may be one the following values:

              - `5m`: 5 minutes
              - `1h`: 1 hour

              Defaults to `5m`. See [prompt caching pricing](https://platform.claude.com/docs/en/build-with-claude/prompt-caching?sdk=http) for details.

              - `"5m"`

              - `"1h"`

          - `citations: optional array of BetaTextCitationParam or null`

            - `BetaCitationCharLocationParam object`

              - `type: "char_location"`

              - `cited_text: string`

              - `document_index: number`

                minimum: 0

              - `document_title: string or null`

                minLength: 1, maxLength: 500

              - `end_char_index: number`

              - `start_char_index: number`

                minimum: 0

            - `BetaCitationPageLocationParam object`

              - `type: "page_location"`

              - `cited_text: string`

              - `document_index: number`

                minimum: 0

              - `document_title: string or null`

                minLength: 1, maxLength: 500

              - `end_page_number: number`

              - `start_page_number: number`

                minimum: 1

            - `BetaCitationContentBlockLocationParam object`

              - `type: "content_block_location"`

              - `cited_text: string`

                The full text of the cited block range, concatenated.

                Always equals the contents of `content[start_block_index:end_block_index]` joined together. The text block is the minimal citable unit; this field is never a substring of a single block. Not counted toward output tokens, and not counted toward input tokens when sent back in subsequent turns.

              - `document_index: number`

                minimum: 0

              - `document_title: string or null`

                minLength: 1, maxLength: 500

              - `end_block_index: number`

                Exclusive 0-based end index of the cited block range in the source's `content` array.

                Always greater than `start_block_index`; a single-block citation has `end_block_index = start_block_index + 1`.

              - `start_block_index: number`

                0-based index of the first cited block in the source's `content` array.

                minimum: 0

            - `BetaCitationWebSearchResultLocationParam object`

              - `type: "web_search_result_location"`

              - `cited_text: string`

              - `encrypted_index: string`

              - `title: string or null`

                minLength: 1, maxLength: 512

              - `url: string`

                minLength: 1

            - `BetaCitationSearchResultLocationParam object`

              - `type: "search_result_location"`

              - `cited_text: string`

                The full text of the cited block range, concatenated.

                Always equals the contents of `content[start_block_index:end_block_index]` joined together. The text block is the minimal citable unit; this field is never a substring of a single block. Not counted toward output tokens, and not counted toward input tokens when sent back in subsequent turns.

              - `end_block_index: number`

                Exclusive 0-based end index of the cited block range in the source's `content` array.

                Always greater than `start_block_index`; a single-block citation has `end_block_index = start_block_index + 1`.

              - `search_result_index: number`

                0-based index of the cited search result among all `search_result` content blocks in the request, in the order they appear across messages and tool results.

                Counted separately from `document_index`; server-side web search results are not included in this count.

                minimum: 0

              - `source: string`

              - `start_block_index: number`

                0-based index of the first cited block in the source's `content` array.

                minimum: 0

              - `title: string or null`

        - `BetaImageBlockParam object`

          - `type: "image"`

          - `source: BetaBase64ImageSource or BetaURLImageSource or BetaFileImageSource`

            - `BetaBase64ImageSource object`

              - `type: "base64"`

              - `data: string`

                format: byte

              - `media_type: "image/jpeg" or "image/png" or "image/gif" or "image/webp"`

                - `"image/jpeg"`

                - `"image/png"`

                - `"image/gif"`

                - `"image/webp"`

            - `BetaURLImageSource object`

              - `type: "url"`

              - `url: string`

            - `BetaFileImageSource object`

              - `type: "file"`

              - `file_id: string`

          - `cache_control: optional BetaCacheControlEphemeral or null`

            Create a cache control breakpoint at this content block.

          - `transformations: optional BetaImageTransformationsParam or null`

            Configures the transformations the server applies to this image before the model observes it. Each key names a condition the server transforms images for; its value selects the transformation applied. Omitted keys keep their default behavior, and an empty object is equivalent to omitting the field.

            - `oversized_image: optional "downsize" or "error"`

              What the server does when this image exceeds the model's maximum image size. `"downsize"` (the default) scales the image down to fit, which changes the dimensions the model observes without telling you. `"error"` instead rejects the request with a 400 error naming the image's dimensions and the largest dimensions that fit, so you can scale the image deliberately — your image is never silently scaled down.

              - `"downsize"`

              - `"error"`

        - `BetaRequestDocumentBlock object`

          - `type: "document"`

          - `source: BetaBase64PDFSource or BetaPlainTextSource or BetaContentBlockSource or 2 more`

            - `BetaBase64PDFSource object`

              - `type: "base64"`

              - `data: string`

                format: byte

              - `media_type: "application/pdf"`

            - `BetaPlainTextSource object`

              - `type: "text"`

              - `data: string`

              - `media_type: "text/plain"`

            - `BetaContentBlockSource object`

              - `type: "content"`

              - `content: string or array of BetaContentBlockSourceContent`

                - `string`

                - `BetaContentBlockSourceContent = array of BetaContentBlockSourceContent`

                  - `BetaTextBlockParam object`

                  - `BetaImageBlockParam object`

            - `BetaURLPDFSource object`

              - `type: "url"`

              - `url: string`

            - `BetaFileDocumentSource object`

              - `type: "file"`

              - `file_id: string`

          - `cache_control: optional BetaCacheControlEphemeral or null`

            Create a cache control breakpoint at this content block.

          - `citations: optional BetaCitationsConfigParam or null`

            - `enabled: optional boolean`

          - `context: optional string or null`

            minLength: 1

          - `title: optional string or null`

            minLength: 1, maxLength: 500

        - `BetaSearchResultBlockParam object`

          - `type: "search_result"`

          - `content: array of BetaTextBlockParam`

            - `type: "text"`

            - `text: string`

              minLength: 1

            - `cache_control: optional BetaCacheControlEphemeral or null`

              Create a cache control breakpoint at this content block.

            - `citations: optional array of BetaTextCitationParam or null`

          - `source: string`

          - `title: string`

          - `cache_control: optional BetaCacheControlEphemeral or null`

            Create a cache control breakpoint at this content block.

          - `citations: optional BetaCitationsConfigParam`

        - `BetaThinkingBlockParam object`

          - `type: "thinking"`

          - `signature: string`

            The `signature` value of this thinking block, exactly as returned by the API in a previous response. Used to verify that the block was generated by Claude.

            Thinking blocks must be passed back unmodified and in their original order; a modified block results in a 400 `invalid_request_error`.

          - `thinking: string`

            The `thinking` text of this block as returned by the API.

        - `BetaRedactedThinkingBlockParam object`

          - `type: "redacted_thinking"`

          - `data: string`

            The `data` value of this redacted thinking block, exactly as returned by the API in a previous response. Opaque and encrypted; pass it back unchanged.

        - `BetaToolUseBlockParam object`

          - `type: "tool_use"`

          - `id: string`

            pattern: ^[a-zA-Z0-9_-]+$

          - `input: map[unknown]`

          - `name: string`

            minLength: 1, maxLength: 200

          - `cache_control: optional BetaCacheControlEphemeral or null`

            Create a cache control breakpoint at this content block.

          - `caller: optional BetaDirectCaller or BetaServerToolCaller or BetaServerToolCaller20260120`

            - `BetaDirectCaller object`

              Tool invocation directly from the model.

              - `type: "direct"`

            - `BetaServerToolCaller object`

              Tool invocation generated by a server-side tool.

              - `type: "code_execution_20250825"`

              - `tool_id: string`

                pattern: ^srvtoolu_[a-zA-Z0-9_]+$

            - `BetaServerToolCaller20260120 object`

              - `type: "code_execution_20260120"`

              - `tool_id: string`

                pattern: ^srvtoolu_[a-zA-Z0-9_]+$

          - `toolset_name: optional string or null`

            For a toolset member tool_use, the toolset family this member belongs to.

            minLength: 1, maxLength: 64, pattern: ^[a-zA-Z0-9_-]+$

        - `BetaToolResultBlockParam object`

          - `type: "tool_result"`

          - `tool_use_id: string`

            pattern: ^[a-zA-Z0-9_-]+$

          - `cache_control: optional BetaCacheControlEphemeral or null`

            Create a cache control breakpoint at this content block.

          - `content: optional string or array of BetaTextBlockParam or BetaImageBlockParam or BetaSearchResultBlockParam or 3 more`

            - `string`

            - `array of BetaTextBlockParam or BetaImageBlockParam or BetaSearchResultBlockParam or 3 more`

              - `BetaTextBlockParam object`

              - `BetaImageBlockParam object`

              - `BetaSearchResultBlockParam object`

              - `BetaRequestDocumentBlock object`

              - `BetaToolReferenceBlockParam object`

                Tool reference block that can be included in tool_result content.

                - `type: "tool_reference"`

                - `tool_name: string`

                  minLength: 1, maxLength: 256, pattern: ^[a-zA-Z0-9_-]{1,256}$

                - `cache_control: optional BetaCacheControlEphemeral or null`

                  Create a cache control breakpoint at this content block.

              - `BetaBrowserStateBlockParam object`

                The caller's browser state after a browser toolset member call —
                the full inventory of open tabs, which tab is active, and any side
                effects (tabs opened, download state changes) the call produced.

                At most one per `tool_result`, only on a non-error result answering a
                browser toolset member `tool_use`. The server renders the
                model-visible text from it; the model never sees the raw fields.

                - `type: "browser_state"`

                - `tabs: array of BetaBrowserStateTabEntry`

                  All tabs open in the browser after this call — the full inventory, not a delta. May be empty. Whenever non-empty, exactly one entry carries `active: true`.

                  maxItems: 100

                  - `tab_id: string`

                    The caller-assigned identifier for this tab, unique within the inventory.

                    minLength: 1, maxLength: 4096, pattern: ^[^\x00-\x1f\x7f-\x9f\u2028\u2029]*$

                  - `title: string`

                    The title of the page the tab is showing. May be empty.

                    maxLength: 4096, pattern: ^[^\x00-\x1f\x7f-\x9f\u2028\u2029]*$

                  - `url: string`

                    The URL of the page the tab is showing. May be empty.

                    maxLength: 4096, pattern: ^[^\x00-\x1f\x7f-\x9f\u2028\u2029]*$

                  - `active: optional boolean`

                    Whether this tab is the active tab after this call. Whenever `tabs` is non-empty, exactly one entry is marked `active: true`.

                - `cache_control: optional BetaCacheControlEphemeral or null`

                  Create a cache control breakpoint at this content block.

                - `state_changes: optional array of BetaBrowserStateChange or null`

                  Tabs opened and download state changes during this call. "Nothing to report" is expressed by omitting the field, never by an empty list.

                  minItems: 1, maxItems: 200

                  - `BetaBrowserStateChangeTabOpened object`

                    A tab this call's execution opened that remains open at its end —
                    the creation delta of the `tabs` inventory, not an event log.

                    Carries only the `tab_id`; the tab's `title` and `url` live on its
                    `tabs` entry, which must include the same `tab_id`. A tab opened
                    during a failed call gets no deferred `tab_opened`; it simply appears
                    in the next result's `tabs` inventory.

                    - `type: "tab_opened"`

                    - `tab_id: string`

                      The `tab_id` of the opened tab, present in `tabs`.

                      minLength: 1, maxLength: 4096, pattern: ^[^\x00-\x1f\x7f-\x9f\u2028\u2029]*$

                  - `BetaBrowserStateChangeDownloadStarted object`

                    A file download that started during this call.

                    - `type: "download_started"`

                    - `download_id: string`

                      The caller-assigned identifier for this download, stable across the state changes reporting it.

                      minLength: 1, maxLength: 4096, pattern: ^[^\x00-\x1f\x7f-\x9f\u2028\u2029]*$

                    - `url: string`

                      The final post-redirect URL the download was served from.

                      maxLength: 4096, pattern: ^[^\x00-\x1f\x7f-\x9f\u2028\u2029]*$

                  - `BetaBrowserStateChangeDownloadCompleted object`

                    A file download that finished during this call, reported with the
                    same `download_id` as its `download_started` — or without a prior
                    `download_started`, when the download finished during the call that
                    started it (at most one state change per `download_id` per result).

                    - `type: "download_completed"`

                    - `download_id: string`

                      The caller-assigned identifier for this download, stable across the state changes reporting it.

                      minLength: 1, maxLength: 4096, pattern: ^[^\x00-\x1f\x7f-\x9f\u2028\u2029]*$

                    - `url: string`

                      The final post-redirect URL the download was served from.

                      maxLength: 4096, pattern: ^[^\x00-\x1f\x7f-\x9f\u2028\u2029]*$

                    - `path: optional string or null`

                      Where the executor saved the file, on the executor's filesystem. Only included when another tool in the same environment can read the file at that path.

                      maxLength: 4096, pattern: ^[^\x00-\x1f\x7f-\x9f\u2028\u2029]*$

                    - `size_bytes: optional number or null`

                      The completed download's size.

                      minimum: 0

                  - `BetaBrowserStateChangeDownloadFailed object`

                    A file download that failed — or was cancelled — during this call.

                    - `type: "download_failed"`

                    - `download_id: string`

                      The caller-assigned identifier for this download, stable across the state changes reporting it.

                      minLength: 1, maxLength: 4096, pattern: ^[^\x00-\x1f\x7f-\x9f\u2028\u2029]*$

                    - `url: string`

                      The final post-redirect URL the download was served from.

                      maxLength: 4096, pattern: ^[^\x00-\x1f\x7f-\x9f\u2028\u2029]*$

                    - `error: optional string or null`

                      The failure or cancellation detail, when known.

                      maxLength: 4096, pattern: ^[^\x00-\x1f\x7f-\x9f\u2028\u2029]*$

          - `is_error: optional boolean`

          - `status: optional "running" or "completed" or "failed"`

            The state of the tool call after this result. `running` keeps the call open, so that later `user` messages can send more results for it. `running` works only for a call to a custom tool that the request defines, and only when the model made that call directly, not from code execution. The request must then declare the `wait_20261101` tool. `completed` and `failed` end the call, and `failed` means the same as `is_error: true`. `status` and `is_error` cannot be sent together. Without `status`, the call ends as `failed` if `is_error` is true, and as `completed` otherwise.

            - `"running"`

            - `"completed"`

            - `"failed"`

          - `toolset_name: optional string or null`

            For a toolset member tool_result, the toolset family of the paired tool_use.

            minLength: 1, maxLength: 64, pattern: ^[a-zA-Z0-9_-]+$

        - `BetaServerToolUseBlockParam object`

          - `type: "server_tool_use"`

          - `id: string`

            pattern: ^srvtoolu_[a-zA-Z0-9_]+$

          - `input: map[unknown]`

          - `name: "advisor" or "web_search" or "web_fetch" or 5 more`

            - `"advisor"`

            - `"web_search"`

            - `"web_fetch"`

            - `"code_execution"`

            - `"bash_code_execution"`

            - `"text_editor_code_execution"`

            - `"tool_search_tool_regex"`

            - `"tool_search_tool_bm25"`

          - `cache_control: optional BetaCacheControlEphemeral or null`

            Create a cache control breakpoint at this content block.

          - `caller: optional BetaDirectCaller or BetaServerToolCaller or BetaServerToolCaller20260120`

            - `BetaDirectCaller object`

              Tool invocation directly from the model.

            - `BetaServerToolCaller object`

              Tool invocation generated by a server-side tool.

            - `BetaServerToolCaller20260120 object`

        - `BetaWebSearchToolResultBlockParam object`

          - `type: "web_search_tool_result"`

          - `content: BetaWebSearchToolResultBlockParamContent`

            - `ResultBlock = array of BetaWebSearchResultBlockParam`

              - `type: "web_search_result"`

              - `encrypted_content: string`

              - `title: string`

              - `url: string`

              - `page_age: optional string or null`

            - `BetaWebSearchToolRequestErrorObject object`

              - `type: "web_search_tool_result_error"`

              - `error_code: BetaWebSearchToolResultErrorCode`

                - `"invalid_tool_input"`

                - `"unavailable"`

                - `"max_uses_exceeded"`

                - `"too_many_requests"`

                - `"query_too_long"`

                - `"request_too_large"`

          - `tool_use_id: string`

            pattern: ^srvtoolu_[a-zA-Z0-9_]+$

          - `cache_control: optional BetaCacheControlEphemeral or null`

            Create a cache control breakpoint at this content block.

          - `caller: optional BetaDirectCaller or BetaServerToolCaller or BetaServerToolCaller20260120`

            - `BetaDirectCaller object`

              Tool invocation directly from the model.

            - `BetaServerToolCaller object`

              Tool invocation generated by a server-side tool.

            - `BetaServerToolCaller20260120 object`

        - `BetaWebFetchToolResultBlockParam object`

          - `type: "web_fetch_tool_result"`

          - `content: BetaWebFetchToolResultErrorBlockParam or BetaWebFetchBlockParam`

            - `BetaWebFetchToolResultErrorBlockParam object`

              - `type: "web_fetch_tool_result_error"`

              - `error_code: BetaWebFetchToolResultErrorCode`

                - `"invalid_tool_input"`

                - `"url_too_long"`

                - `"url_not_allowed"`

                - `"url_not_in_prior_context"`

                - `"url_not_accessible"`

                - `"unsupported_content_type"`

                - `"too_many_requests"`

                - `"max_uses_exceeded"`

                - `"unavailable"`

                - `"content_too_large"`

            - `BetaWebFetchBlockParam object`

              - `type: "web_fetch_result"`

              - `content: BetaRequestDocumentBlock`

              - `url: string`

                Fetched content URL

              - `retrieved_at: optional string or null`

                ISO 8601 timestamp when the content was retrieved

          - `tool_use_id: string`

            pattern: ^srvtoolu_[a-zA-Z0-9_]+$

          - `cache_control: optional BetaCacheControlEphemeral or null`

            Create a cache control breakpoint at this content block.

          - `caller: optional BetaDirectCaller or BetaServerToolCaller or BetaServerToolCaller20260120`

            - `BetaDirectCaller object`

              Tool invocation directly from the model.

            - `BetaServerToolCaller object`

              Tool invocation generated by a server-side tool.

            - `BetaServerToolCaller20260120 object`

        - `BetaAdvisorToolResultBlockParam object`

          - `type: "advisor_tool_result"`

          - `content: BetaAdvisorToolResultErrorParam or BetaAdvisorResultBlockParam or BetaAdvisorRedactedResultBlockParam`

            - `BetaAdvisorToolResultErrorParam object`

              - `type: "advisor_tool_result_error"`

              - `error_code: "max_uses_exceeded" or "prompt_too_long" or "too_many_requests" or 4 more`

                - `"max_uses_exceeded"`

                - `"prompt_too_long"`

                - `"too_many_requests"`

                - `"overloaded"`

                - `"unavailable"`

                - `"execution_time_exceeded"`

                - `"model_not_found"`

            - `BetaAdvisorResultBlockParam object`

              - `type: "advisor_result"`

              - `text: string`

              - `stop_reason: optional string or null`

            - `BetaAdvisorRedactedResultBlockParam object`

              - `type: "advisor_redacted_result"`

              - `encrypted_content: string`

                Opaque blob produced by a prior response; must be round-tripped verbatim.

              - `stop_reason: optional string or null`

          - `tool_use_id: string`

            pattern: ^srvtoolu_[a-zA-Z0-9_]+$

          - `cache_control: optional BetaCacheControlEphemeral or null`

            Create a cache control breakpoint at this content block.

        - `BetaCodeExecutionToolResultBlockParam object`

          - `type: "code_execution_tool_result"`

          - `content: BetaCodeExecutionToolResultBlockParamContent`

            - `BetaCodeExecutionToolResultErrorParam object`

              - `type: "code_execution_tool_result_error"`

              - `error_code: BetaCodeExecutionToolResultErrorCode`

                - `"invalid_tool_input"`

                - `"unavailable"`

                - `"too_many_requests"`

                - `"execution_time_exceeded"`

            - `BetaCodeExecutionResultBlockParam object`

              - `type: "code_execution_result"`

              - `content: array of BetaCodeExecutionOutputBlockParam`

                - `type: "code_execution_output"`

                - `file_id: string`

              - `return_code: number`

              - `stderr: string`

              - `stdout: string`

            - `BetaEncryptedCodeExecutionResultBlockParam object`

              The output and exit code of Python code that Claude ran with the code execution tool, with standard output in encrypted form, sent back in a later request.

              - `type: "encrypted_code_execution_result"`

              - `content: array of BetaCodeExecutionOutputBlockParam`

                - `type: "code_execution_output"`

                - `file_id: string`

              - `encrypted_stdout: string`

              - `return_code: number`

              - `stderr: string`

          - `tool_use_id: string`

            pattern: ^srvtoolu_[a-zA-Z0-9_]+$

          - `cache_control: optional BetaCacheControlEphemeral or null`

            Create a cache control breakpoint at this content block.

        - `BetaBashCodeExecutionToolResultBlockParam object`

          - `type: "bash_code_execution_tool_result"`

          - `content: BetaBashCodeExecutionToolResultErrorParam or BetaBashCodeExecutionResultBlockParam`

            - `BetaBashCodeExecutionToolResultErrorParam object`

              - `type: "bash_code_execution_tool_result_error"`

              - `error_code: "invalid_tool_input" or "unavailable" or "too_many_requests" or 2 more`

                - `"invalid_tool_input"`

                - `"unavailable"`

                - `"too_many_requests"`

                - `"execution_time_exceeded"`

                - `"output_file_too_large"`

            - `BetaBashCodeExecutionResultBlockParam object`

              - `type: "bash_code_execution_result"`

              - `content: array of BetaBashCodeExecutionOutputBlockParam`

                - `type: "bash_code_execution_output"`

                - `file_id: string`

              - `return_code: number`

              - `stderr: string`

              - `stdout: string`

          - `tool_use_id: string`

            pattern: ^srvtoolu_[a-zA-Z0-9_]+$

          - `cache_control: optional BetaCacheControlEphemeral or null`

            Create a cache control breakpoint at this content block.

        - `BetaTextEditorCodeExecutionToolResultBlockParam object`

          - `type: "text_editor_code_execution_tool_result"`

          - `content: BetaTextEditorCodeExecutionToolResultErrorParam or BetaTextEditorCodeExecutionViewResultBlockParam or BetaTextEditorCodeExecutionCreateResultBlockParam or BetaTextEditorCodeExecutionStrReplaceResultBlockParam`

            - `BetaTextEditorCodeExecutionToolResultErrorParam object`

              - `type: "text_editor_code_execution_tool_result_error"`

              - `error_code: "invalid_tool_input" or "unavailable" or "too_many_requests" or 2 more`

                - `"invalid_tool_input"`

                - `"unavailable"`

                - `"too_many_requests"`

                - `"execution_time_exceeded"`

                - `"file_not_found"`

              - `error_message: optional string or null`

            - `BetaTextEditorCodeExecutionViewResultBlockParam object`

              - `type: "text_editor_code_execution_view_result"`

              - `content: string`

              - `file_type: "text" or "image" or "pdf"`

                - `"text"`

                - `"image"`

                - `"pdf"`

              - `num_lines: optional number or null`

              - `start_line: optional number or null`

              - `total_lines: optional number or null`

            - `BetaTextEditorCodeExecutionCreateResultBlockParam object`

              - `type: "text_editor_code_execution_create_result"`

              - `is_file_update: boolean`

            - `BetaTextEditorCodeExecutionStrReplaceResultBlockParam object`

              - `type: "text_editor_code_execution_str_replace_result"`

              - `lines: optional array of string or null`

              - `new_lines: optional number or null`

              - `new_start: optional number or null`

              - `old_lines: optional number or null`

              - `old_start: optional number or null`

          - `tool_use_id: string`

            pattern: ^srvtoolu_[a-zA-Z0-9_]+$

          - `cache_control: optional BetaCacheControlEphemeral or null`

            Create a cache control breakpoint at this content block.

        - `BetaToolSearchToolResultBlockParam object`

          - `type: "tool_search_tool_result"`

          - `content: BetaToolSearchToolResultErrorParam or BetaToolSearchToolSearchResultBlockParam`

            - `BetaToolSearchToolResultErrorParam object`

              - `type: "tool_search_tool_result_error"`

              - `error_code: "invalid_tool_input" or "unavailable" or "too_many_requests" or "execution_time_exceeded"`

                - `"invalid_tool_input"`

                - `"unavailable"`

                - `"too_many_requests"`

                - `"execution_time_exceeded"`

              - `error_message: optional string or null`

            - `BetaToolSearchToolSearchResultBlockParam object`

              - `type: "tool_search_tool_search_result"`

              - `tool_references: array of BetaToolReferenceBlockParam`

                - `type: "tool_reference"`

                - `tool_name: string`

                  minLength: 1, maxLength: 256, pattern: ^[a-zA-Z0-9_-]{1,256}$

                - `cache_control: optional BetaCacheControlEphemeral or null`

                  Create a cache control breakpoint at this content block.

          - `tool_use_id: string`

            pattern: ^srvtoolu_[a-zA-Z0-9_]+$

          - `cache_control: optional BetaCacheControlEphemeral or null`

            Create a cache control breakpoint at this content block.

        - `BetaMCPToolUseBlockParam object`

          - `type: "mcp_tool_use"`

          - `id: string`

            pattern: ^[a-zA-Z0-9_-]+$

          - `input: map[unknown]`

          - `name: string`

          - `server_name: string`

            The name of the MCP server

          - `cache_control: optional BetaCacheControlEphemeral or null`

            Create a cache control breakpoint at this content block.

        - `BetaRequestMCPToolResultBlockParam object`

          - `type: "mcp_tool_result"`

          - `tool_use_id: string`

            pattern: ^[a-zA-Z0-9_-]+$

          - `cache_control: optional BetaCacheControlEphemeral or null`

            Create a cache control breakpoint at this content block.

          - `content: optional string or array of BetaMCPToolResultContentParam`

            - `string`

            - `BetaMCPToolResultBlockParamContent = array of BetaMCPToolResultContentParam`

              - `BetaTextBlockParam object`

              - `BetaMCPToolResultImageBlockParam object`

                An image from an MCP tool's result, sent back from an earlier response.

                - `type: "image"`

                - `source: BetaBase64ImageSource`

                  The image's media type and base64 data.

                  - `BetaBase64ImageSource object`

                - `transformations: optional BetaImageTransformationsParam or null`

                  Configures the transformations the server applies to this image before the model observes it.

          - `is_error: optional boolean`

        - `BetaContainerUploadBlockParam object`

          A content block that represents a file to be uploaded to the container
          Files uploaded via this block will be available in the container's input directory.

          - `type: "container_upload"`

          - `file_id: string`

          - `cache_control: optional BetaCacheControlEphemeral or null`

            Create a cache control breakpoint at this content block.

        - `BetaCompactionBlockParam object`

          A compaction block containing summary of previous context.

          Users should round-trip these blocks from responses to subsequent requests
          to maintain context across compaction boundaries.

          When content is None, the block represents a failed compaction. The server
          treats these as no-ops. Empty string content is not allowed.

          - `type: "compaction"`

          - `cache_control: optional BetaCacheControlEphemeral or null`

            Create a cache control breakpoint at this content block.

          - `content: optional string or null`

            Summary of previously compacted content, or null if compaction failed

          - `encrypted_content: optional string or null`

            Opaque metadata from prior compaction, to be round-tripped verbatim

          - `signature: optional string or null`

            The block's signature as returned, to be sent back verbatim

          - `tool_changes: optional array of BetaRequestToolAdditionBlock or BetaRequestToolRemovalBlock or null`

            The tool changes of the compacted range, as the server returned them on this block: the `tool_addition` and `tool_removal` entries that take the request's `tools` to the tool set in effect at the end of the range. Send them back unchanged with the block.

            - `BetaRequestToolAdditionBlock object`

              Mid-conversation directive to make a tool available.

              `tool` is a reference to a tool (or MCP toolset) declared in the
              request's `tools`. Under the `inline-tools-2026-09-15` beta it may
              instead be a reference to a tool defined earlier in `messages`, or a
              `tool_definition` object that carries an inline tool definition in
              `definition` (the same object a `tools` entry holds). An `mcp_toolset`
              definition also requires `mcp-client-2026-09-15` or a later MCP beta. The tool is
              offered to the model from this point in the conversation onward.

              - `type: "tool_addition"`

              - `tool: BetaToolChangeToolReference or BetaToolChangeMCPToolReference or BetaToolChangeMCPToolsetReference or BetaToolChangeToolDefinitionParam`

                - `BetaToolChangeToolReference object`

                  Reference to a single tool, by the name the model uses to call it: a
                  tool declared in `tools` or defined by an earlier `tool_addition`
                  block. Does not accept the composed `{server}_{name}` form the server
                  assigns to MCP-resolved tools; use `mcp_tool_reference` or
                  `mcp_toolset_reference` for those.

                  - `type: "tool_reference"`

                  - `name: string`

                    pattern: ^[a-zA-Z0-9_-]{1,128}$

                - `BetaToolChangeMCPToolReference object`

                  Reference to a single MCP tool by its server and remote name; the
                  same `server_name`/`name` pair `mcp_tool_use` carries.

                  - `type: "mcp_tool_reference"`

                  - `name: string`

                  - `server_name: string`

                - `BetaToolChangeMCPToolsetReference object`

                  Reference to every tool in the named MCP server's toolset.

                  - `type: "mcp_toolset_reference"`

                  - `server_name: string`

                - `BetaToolChangeToolDefinitionParam object`

                  A tool defined by value: `definition` is a `tools` entry (any kind
                  `tools` accepts, an MCP toolset included). An `mcp_toolset` given here
                  also requires `mcp-client-2026-09-15` or a later MCP beta.

                  - `type: "tool_definition"`

                  - `definition: BetaToolUnion`

                    - `BetaTool object`

                      - `type: optional "custom" or null`

                      - `input_schema: object`

                        [JSON schema](https://json-schema.org/draft/2020-12) for this tool's input.

                        This defines the shape of the `input` that your tool accepts and that the model will produce.

                        - `type: "object"`

                        - `properties: optional map[unknown] or null`

                        - `required: optional array of string or null`

                      - `name: string`

                        Name of the tool.

                        This is how the tool will be called by the model and in `tool_use` blocks.

                        minLength: 1, maxLength: 128, pattern: ^[a-zA-Z0-9_-]{1,128}$

                      - `allowed_callers: optional array of "direct" or "code_execution_20250825" or "code_execution_20260120" or "code_execution_20260521"`

                        - `"direct"`

                        - `"code_execution_20250825"`

                        - `"code_execution_20260120"`

                        - `"code_execution_20260521"`

                      - `cache_control: optional BetaCacheControlEphemeral or null`

                        Create a cache control breakpoint at this content block.

                      - `defer_loading: optional boolean`

                        If true, tool will not be included in initial system prompt. Only loaded when returned via tool_reference from tool search.

                      - `description: optional string`

                        Description of what this tool does.

                        Tool descriptions should be as detailed as possible. The more information that the model has about what the tool is and how to use it, the better it will perform. You can use natural language descriptions to reinforce important aspects of the tool input JSON schema.

                      - `eager_input_streaming: optional boolean or null`

                        Enable eager input streaming for this tool. When true, tool input parameters will be streamed incrementally as they are generated, and types will be inferred on-the-fly rather than buffering the full JSON output. When false, streaming is disabled for this tool even if the fine-grained-tool-streaming beta is active. When null (default), uses the default behavior based on beta headers.

                      - `input_examples: optional array of map[unknown]`

                      - `strict: optional boolean`

                        When true, guarantees schema validation on tool names and inputs

                    - `BetaToolBash20241022 object`

                      - `type: "bash_20241022"`

                      - `name: "bash"`

                        Name of the tool.

                        This is how the tool will be called by the model and in `tool_use` blocks.

                      - `allowed_callers: optional array of "direct" or "code_execution_20250825" or "code_execution_20260120" or "code_execution_20260521"`

                        - `"direct"`

                        - `"code_execution_20250825"`

                        - `"code_execution_20260120"`

                        - `"code_execution_20260521"`

                      - `cache_control: optional BetaCacheControlEphemeral or null`

                        Create a cache control breakpoint at this content block.

                      - `defer_loading: optional boolean`

                        If true, tool will not be included in initial system prompt. Only loaded when returned via tool_reference from tool search.

                      - `input_examples: optional array of map[unknown]`

                      - `strict: optional boolean`

                        When true, guarantees schema validation on tool names and inputs

                    - `BetaToolBash20250124 object`

                      - `type: "bash_20250124"`

                      - `name: "bash"`

                        Name of the tool.

                        This is how the tool will be called by the model and in `tool_use` blocks.

                      - `allowed_callers: optional array of "direct" or "code_execution_20250825" or "code_execution_20260120" or "code_execution_20260521"`

                        - `"direct"`

                        - `"code_execution_20250825"`

                        - `"code_execution_20260120"`

                        - `"code_execution_20260521"`

                      - `cache_control: optional BetaCacheControlEphemeral or null`

                        Create a cache control breakpoint at this content block.

                      - `defer_loading: optional boolean`

                        If true, tool will not be included in initial system prompt. Only loaded when returned via tool_reference from tool search.

                      - `input_examples: optional array of map[unknown]`

                      - `strict: optional boolean`

                        When true, guarantees schema validation on tool names and inputs

                    - `BetaCodeExecutionTool20250522 object`

                      - `type: "code_execution_20250522"`

                      - `name: "code_execution"`

                        Name of the tool.

                        This is how the tool will be called by the model and in `tool_use` blocks.

                      - `allowed_callers: optional array of "direct" or "code_execution_20250825" or "code_execution_20260120" or "code_execution_20260521"`

                        - `"direct"`

                        - `"code_execution_20250825"`

                        - `"code_execution_20260120"`

                        - `"code_execution_20260521"`

                      - `cache_control: optional BetaCacheControlEphemeral or null`

                        Create a cache control breakpoint at this content block.

                      - `defer_loading: optional boolean`

                        If true, tool will not be included in initial system prompt. Only loaded when returned via tool_reference from tool search.

                      - `strict: optional boolean`

                        When true, guarantees schema validation on tool names and inputs

                    - `BetaCodeExecutionTool20250825 object`

                      - `type: "code_execution_20250825"`

                      - `name: "code_execution"`

                        Name of the tool.

                        This is how the tool will be called by the model and in `tool_use` blocks.

                      - `allowed_callers: optional array of "direct" or "code_execution_20250825" or "code_execution_20260120" or "code_execution_20260521"`

                        - `"direct"`

                        - `"code_execution_20250825"`

                        - `"code_execution_20260120"`

                        - `"code_execution_20260521"`

                      - `cache_control: optional BetaCacheControlEphemeral or null`

                        Create a cache control breakpoint at this content block.

                      - `defer_loading: optional boolean`

                        If true, tool will not be included in initial system prompt. Only loaded when returned via tool_reference from tool search.

                      - `strict: optional boolean`

                        When true, guarantees schema validation on tool names and inputs

                    - `BetaCodeExecutionTool20260120 object`

                      A `tools` entry for the code execution tool, version `code_execution_20260120`. It adds REPL state persistence to version `code_execution_20250825`.

                      REPL state persistence applies with programmatic tool calling. With it, the Python interpreter state, such as variable bindings, persists across requests that reuse the container.

                      See the [code execution tool guide](https://platform.claude.com/docs/en/agents-and-tools/tool-use/code-execution-tool?sdk=http#tool-versions) to learn what each tool version adds.

                      - `type: "code_execution_20260120"`

                      - `name: "code_execution"`

                        Name of the tool.

                        This is how the tool will be called by the model and in `tool_use` blocks.

                      - `allowed_callers: optional array of "direct" or "code_execution_20250825" or "code_execution_20260120" or "code_execution_20260521"`

                        - `"direct"`

                        - `"code_execution_20250825"`

                        - `"code_execution_20260120"`

                        - `"code_execution_20260521"`

                      - `cache_control: optional BetaCacheControlEphemeral or null`

                        Create a cache control breakpoint at this content block.

                      - `defer_loading: optional boolean`

                        If true, tool will not be included in initial system prompt. Only loaded when returned via tool_reference from tool search.

                      - `strict: optional boolean`

                        When true, guarantees schema validation on tool names and inputs

                    - `BetaCodeExecutionTool20260521 object`

                      Code execution tool with REPL state persistence.

                      - `type: "code_execution_20260521"`

                      - `name: "code_execution"`

                        Name of the tool.

                        This is how the tool will be called by the model and in `tool_use` blocks.

                      - `allowed_callers: optional array of "direct" or "code_execution_20250825" or "code_execution_20260120" or "code_execution_20260521"`

                        - `"direct"`

                        - `"code_execution_20250825"`

                        - `"code_execution_20260120"`

                        - `"code_execution_20260521"`

                      - `cache_control: optional BetaCacheControlEphemeral or null`

                        Create a cache control breakpoint at this content block.

                      - `defer_loading: optional boolean`

                        If true, tool will not be included in initial system prompt. Only loaded when returned via tool_reference from tool search.

                      - `strict: optional boolean`

                        When true, guarantees schema validation on tool names and inputs

                    - `BetaBrowserToolset20260801 object`

                      The browser toolset: a single `tools[]` entry (carrying no
                      `name`) that declares the browser tool family. The model is served
                      the family's tool with any members disabled via `configs` removed
                      from its schema.

                      - `type: "browser_toolset_20260801"`

                      - `cache_control: optional BetaCacheControlEphemeral or null`

                        Create a cache control breakpoint at this content block.

                      - `configs: optional BetaBrowserToolsetConfigs or null`

                        Sparse per-member overrides, keyed by member name. Absent, null, and {} are equivalent; a member's defaults apply wherever its key is absent.

                        - `type: optional BetaBrowserTypeConfig or null`

                          `type`'s config overrides.

                          - `defer_loading: optional boolean or null`

                            Defer loading for this member. Must resolve to the same value on every enabled member of the toolset.

                          - `enabled: optional boolean or null`

                            Whether this member is offered to the model. Default is per member, per the toolset's documentation. A member whose enabled resolves false is withheld from the served schema.

                        - `close_tab: optional BetaBrowserCloseTabConfig or null`

                          `close_tab`'s config overrides.

                          - `defer_loading: optional boolean or null`

                            Defer loading for this member. Must resolve to the same value on every enabled member of the toolset.

                          - `enabled: optional boolean or null`

                            Whether this member is offered to the model. Default is per member, per the toolset's documentation. A member whose enabled resolves false is withheld from the served schema.

                        - `double_click: optional BetaBrowserDoubleClickConfig or null`

                          `double_click`'s config overrides.

                          - `defer_loading: optional boolean or null`

                            Defer loading for this member. Must resolve to the same value on every enabled member of the toolset.

                          - `enabled: optional boolean or null`

                            Whether this member is offered to the model. Default is per member, per the toolset's documentation. A member whose enabled resolves false is withheld from the served schema.

                        - `file_upload: optional BetaBrowserFileUploadConfig or null`

                          `file_upload`'s config overrides.

                          - `defer_loading: optional boolean or null`

                            Defer loading for this member. Must resolve to the same value on every enabled member of the toolset.

                          - `enabled: optional boolean or null`

                            Whether this member is offered to the model. Default is per member, per the toolset's documentation. A member whose enabled resolves false is withheld from the served schema.

                        - `find: optional BetaBrowserFindConfig or null`

                          `find`'s config overrides.

                          - `defer_loading: optional boolean or null`

                            Defer loading for this member. Must resolve to the same value on every enabled member of the toolset.

                          - `enabled: optional boolean or null`

                            Whether this member is offered to the model. Default is per member, per the toolset's documentation. A member whose enabled resolves false is withheld from the served schema.

                        - `form_input: optional BetaBrowserFormInputConfig or null`

                          `form_input`'s config overrides.

                          - `defer_loading: optional boolean or null`

                            Defer loading for this member. Must resolve to the same value on every enabled member of the toolset.

                          - `enabled: optional boolean or null`

                            Whether this member is offered to the model. Default is per member, per the toolset's documentation. A member whose enabled resolves false is withheld from the served schema.

                        - `get_page_text: optional BetaBrowserGetPageTextConfig or null`

                          `get_page_text`'s config overrides.

                          - `defer_loading: optional boolean or null`

                            Defer loading for this member. Must resolve to the same value on every enabled member of the toolset.

                          - `enabled: optional boolean or null`

                            Whether this member is offered to the model. Default is per member, per the toolset's documentation. A member whose enabled resolves false is withheld from the served schema.

                        - `hold_key: optional BetaBrowserHoldKeyConfig or null`

                          `hold_key`'s config overrides.

                          - `defer_loading: optional boolean or null`

                            Defer loading for this member. Must resolve to the same value on every enabled member of the toolset.

                          - `enabled: optional boolean or null`

                            Whether this member is offered to the model. Default is per member, per the toolset's documentation. A member whose enabled resolves false is withheld from the served schema.

                        - `hover: optional BetaBrowserHoverConfig or null`

                          `hover`'s config overrides.

                          - `defer_loading: optional boolean or null`

                            Defer loading for this member. Must resolve to the same value on every enabled member of the toolset.

                          - `enabled: optional boolean or null`

                            Whether this member is offered to the model. Default is per member, per the toolset's documentation. A member whose enabled resolves false is withheld from the served schema.

                        - `javascript_exec: optional BetaBrowserJavaScriptExecConfig or null`

                          `javascript_exec`'s config overrides.

                          - `defer_loading: optional boolean or null`

                            Defer loading for this member. Must resolve to the same value on every enabled member of the toolset.

                          - `enabled: optional boolean or null`

                            Whether this member is offered to the model. Default is per member, per the toolset's documentation. A member whose enabled resolves false is withheld from the served schema.

                        - `key: optional BetaBrowserKeyConfig or null`

                          `key`'s config overrides.

                          - `defer_loading: optional boolean or null`

                            Defer loading for this member. Must resolve to the same value on every enabled member of the toolset.

                          - `enabled: optional boolean or null`

                            Whether this member is offered to the model. Default is per member, per the toolset's documentation. A member whose enabled resolves false is withheld from the served schema.

                        - `left_click: optional BetaBrowserLeftClickConfig or null`

                          `left_click`'s config overrides.

                          - `defer_loading: optional boolean or null`

                            Defer loading for this member. Must resolve to the same value on every enabled member of the toolset.

                          - `enabled: optional boolean or null`

                            Whether this member is offered to the model. Default is per member, per the toolset's documentation. A member whose enabled resolves false is withheld from the served schema.

                        - `left_click_drag: optional BetaBrowserLeftClickDragConfig or null`

                          `left_click_drag`'s config overrides.

                          - `defer_loading: optional boolean or null`

                            Defer loading for this member. Must resolve to the same value on every enabled member of the toolset.

                          - `enabled: optional boolean or null`

                            Whether this member is offered to the model. Default is per member, per the toolset's documentation. A member whose enabled resolves false is withheld from the served schema.

                        - `left_mouse_down: optional BetaBrowserLeftMouseDownConfig or null`

                          `left_mouse_down`'s config overrides.

                          - `defer_loading: optional boolean or null`

                            Defer loading for this member. Must resolve to the same value on every enabled member of the toolset.

                          - `enabled: optional boolean or null`

                            Whether this member is offered to the model. Default is per member, per the toolset's documentation. A member whose enabled resolves false is withheld from the served schema.

                        - `left_mouse_up: optional BetaBrowserLeftMouseUpConfig or null`

                          `left_mouse_up`'s config overrides.

                          - `defer_loading: optional boolean or null`

                            Defer loading for this member. Must resolve to the same value on every enabled member of the toolset.

                          - `enabled: optional boolean or null`

                            Whether this member is offered to the model. Default is per member, per the toolset's documentation. A member whose enabled resolves false is withheld from the served schema.

                        - `list_tabs: optional BetaBrowserListTabsConfig or null`

                          `list_tabs`'s config overrides.

                          - `defer_loading: optional boolean or null`

                            Defer loading for this member. Must resolve to the same value on every enabled member of the toolset.

                          - `enabled: optional boolean or null`

                            Whether this member is offered to the model. Default is per member, per the toolset's documentation. A member whose enabled resolves false is withheld from the served schema.

                        - `middle_click: optional BetaBrowserMiddleClickConfig or null`

                          `middle_click`'s config overrides.

                          - `defer_loading: optional boolean or null`

                            Defer loading for this member. Must resolve to the same value on every enabled member of the toolset.

                          - `enabled: optional boolean or null`

                            Whether this member is offered to the model. Default is per member, per the toolset's documentation. A member whose enabled resolves false is withheld from the served schema.

                        - `mouse_move: optional BetaBrowserMouseMoveConfig or null`

                          `mouse_move`'s config overrides.

                          - `defer_loading: optional boolean or null`

                            Defer loading for this member. Must resolve to the same value on every enabled member of the toolset.

                          - `enabled: optional boolean or null`

                            Whether this member is offered to the model. Default is per member, per the toolset's documentation. A member whose enabled resolves false is withheld from the served schema.

                        - `navigate: optional BetaBrowserNavigateConfig or null`

                          `navigate`'s config overrides.

                          - `defer_loading: optional boolean or null`

                            Defer loading for this member. Must resolve to the same value on every enabled member of the toolset.

                          - `enabled: optional boolean or null`

                            Whether this member is offered to the model. Default is per member, per the toolset's documentation. A member whose enabled resolves false is withheld from the served schema.

                        - `new_tab: optional BetaBrowserNewTabConfig or null`

                          `new_tab`'s config overrides.

                          - `defer_loading: optional boolean or null`

                            Defer loading for this member. Must resolve to the same value on every enabled member of the toolset.

                          - `enabled: optional boolean or null`

                            Whether this member is offered to the model. Default is per member, per the toolset's documentation. A member whose enabled resolves false is withheld from the served schema.

                        - `read_console: optional BetaBrowserReadConsoleConfig or null`

                          `read_console`'s config overrides.

                          - `defer_loading: optional boolean or null`

                            Defer loading for this member. Must resolve to the same value on every enabled member of the toolset.

                          - `enabled: optional boolean or null`

                            Whether this member is offered to the model. Default is per member, per the toolset's documentation. A member whose enabled resolves false is withheld from the served schema.

                        - `read_network: optional BetaBrowserReadNetworkConfig or null`

                          `read_network`'s config overrides.

                          - `defer_loading: optional boolean or null`

                            Defer loading for this member. Must resolve to the same value on every enabled member of the toolset.

                          - `enabled: optional boolean or null`

                            Whether this member is offered to the model. Default is per member, per the toolset's documentation. A member whose enabled resolves false is withheld from the served schema.

                        - `read_page: optional BetaBrowserReadPageConfig or null`

                          `read_page`'s config overrides.

                          - `defer_loading: optional boolean or null`

                            Defer loading for this member. Must resolve to the same value on every enabled member of the toolset.

                          - `enabled: optional boolean or null`

                            Whether this member is offered to the model. Default is per member, per the toolset's documentation. A member whose enabled resolves false is withheld from the served schema.

                        - `right_click: optional BetaBrowserRightClickConfig or null`

                          `right_click`'s config overrides.

                          - `defer_loading: optional boolean or null`

                            Defer loading for this member. Must resolve to the same value on every enabled member of the toolset.

                          - `enabled: optional boolean or null`

                            Whether this member is offered to the model. Default is per member, per the toolset's documentation. A member whose enabled resolves false is withheld from the served schema.

                        - `screenshot: optional BetaBrowserScreenshotConfig or null`

                          `screenshot`'s config overrides.

                          - `defer_loading: optional boolean or null`

                            Defer loading for this member. Must resolve to the same value on every enabled member of the toolset.

                          - `enabled: optional boolean or null`

                            Whether this member is offered to the model. Default is per member, per the toolset's documentation. A member whose enabled resolves false is withheld from the served schema.

                        - `scroll: optional BetaBrowserScrollConfig or null`

                          `scroll`'s config overrides.

                          - `defer_loading: optional boolean or null`

                            Defer loading for this member. Must resolve to the same value on every enabled member of the toolset.

                          - `enabled: optional boolean or null`

                            Whether this member is offered to the model. Default is per member, per the toolset's documentation. A member whose enabled resolves false is withheld from the served schema.

                        - `scroll_to: optional BetaBrowserScrollToConfig or null`

                          `scroll_to`'s config overrides.

                          - `defer_loading: optional boolean or null`

                            Defer loading for this member. Must resolve to the same value on every enabled member of the toolset.

                          - `enabled: optional boolean or null`

                            Whether this member is offered to the model. Default is per member, per the toolset's documentation. A member whose enabled resolves false is withheld from the served schema.

                        - `switch_tab: optional BetaBrowserSwitchTabConfig or null`

                          `switch_tab`'s config overrides.

                          - `defer_loading: optional boolean or null`

                            Defer loading for this member. Must resolve to the same value on every enabled member of the toolset.

                          - `enabled: optional boolean or null`

                            Whether this member is offered to the model. Default is per member, per the toolset's documentation. A member whose enabled resolves false is withheld from the served schema.

                        - `triple_click: optional BetaBrowserTripleClickConfig or null`

                          `triple_click`'s config overrides.

                          - `defer_loading: optional boolean or null`

                            Defer loading for this member. Must resolve to the same value on every enabled member of the toolset.

                          - `enabled: optional boolean or null`

                            Whether this member is offered to the model. Default is per member, per the toolset's documentation. A member whose enabled resolves false is withheld from the served schema.

                        - `wait: optional BetaBrowserWaitConfig or null`

                          `wait`'s config overrides.

                          - `defer_loading: optional boolean or null`

                            Defer loading for this member. Must resolve to the same value on every enabled member of the toolset.

                          - `enabled: optional boolean or null`

                            Whether this member is offered to the model. Default is per member, per the toolset's documentation. A member whose enabled resolves false is withheld from the served schema.

                        - `zoom: optional BetaBrowserZoomConfig or null`

                          `zoom`'s config overrides.

                          - `defer_loading: optional boolean or null`

                            Defer loading for this member. Must resolve to the same value on every enabled member of the toolset.

                          - `enabled: optional boolean or null`

                            Whether this member is offered to the model. Default is per member, per the toolset's documentation. A member whose enabled resolves false is withheld from the served schema.

                    - `BetaToolComputerUse20241022 object`

                      - `type: "computer_20241022"`

                      - `display_height_px: number`

                        The height of the display in pixels.

                        minimum: 1

                      - `display_width_px: number`

                        The width of the display in pixels.

                        minimum: 1

                      - `name: "computer"`

                        Name of the tool.

                        This is how the tool will be called by the model and in `tool_use` blocks.

                      - `allowed_callers: optional array of "direct" or "code_execution_20250825" or "code_execution_20260120" or "code_execution_20260521"`

                        - `"direct"`

                        - `"code_execution_20250825"`

                        - `"code_execution_20260120"`

                        - `"code_execution_20260521"`

                      - `cache_control: optional BetaCacheControlEphemeral or null`

                        Create a cache control breakpoint at this content block.

                      - `defer_loading: optional boolean`

                        If true, tool will not be included in initial system prompt. Only loaded when returned via tool_reference from tool search.

                      - `display_number: optional number or null`

                        The X11 display number (e.g. 0, 1) for the display.

                        minimum: 0

                      - `input_examples: optional array of map[unknown]`

                      - `strict: optional boolean`

                        When true, guarantees schema validation on tool names and inputs

                    - `BetaMemoryTool20250818 object`

                      - `type: "memory_20250818"`

                      - `name: "memory"`

                        Name of the tool.

                        This is how the tool will be called by the model and in `tool_use` blocks.

                      - `allowed_callers: optional array of "direct" or "code_execution_20250825" or "code_execution_20260120" or "code_execution_20260521"`

                        - `"direct"`

                        - `"code_execution_20250825"`

                        - `"code_execution_20260120"`

                        - `"code_execution_20260521"`

                      - `cache_control: optional BetaCacheControlEphemeral or null`

                        Create a cache control breakpoint at this content block.

                      - `defer_loading: optional boolean`

                        If true, tool will not be included in initial system prompt. Only loaded when returned via tool_reference from tool search.

                      - `input_examples: optional array of map[unknown]`

                      - `strict: optional boolean`

                        When true, guarantees schema validation on tool names and inputs

                    - `BetaToolComputerUse20250124 object`

                      - `type: "computer_20250124"`

                      - `display_height_px: number`

                        The height of the display in pixels.

                        minimum: 1

                      - `display_width_px: number`

                        The width of the display in pixels.

                        minimum: 1

                      - `name: "computer"`

                        Name of the tool.

                        This is how the tool will be called by the model and in `tool_use` blocks.

                      - `allowed_callers: optional array of "direct" or "code_execution_20250825" or "code_execution_20260120" or "code_execution_20260521"`

                        - `"direct"`

                        - `"code_execution_20250825"`

                        - `"code_execution_20260120"`

                        - `"code_execution_20260521"`

                      - `cache_control: optional BetaCacheControlEphemeral or null`

                        Create a cache control breakpoint at this content block.

                      - `defer_loading: optional boolean`

                        If true, tool will not be included in initial system prompt. Only loaded when returned via tool_reference from tool search.

                      - `display_number: optional number or null`

                        The X11 display number (e.g. 0, 1) for the display.

                        minimum: 0

                      - `input_examples: optional array of map[unknown]`

                      - `strict: optional boolean`

                        When true, guarantees schema validation on tool names and inputs

                    - `BetaToolTextEditor20241022 object`

                      - `type: "text_editor_20241022"`

                      - `name: "str_replace_editor"`

                        Name of the tool.

                        This is how the tool will be called by the model and in `tool_use` blocks.

                      - `allowed_callers: optional array of "direct" or "code_execution_20250825" or "code_execution_20260120" or "code_execution_20260521"`

                        - `"direct"`

                        - `"code_execution_20250825"`

                        - `"code_execution_20260120"`

                        - `"code_execution_20260521"`

                      - `cache_control: optional BetaCacheControlEphemeral or null`

                        Create a cache control breakpoint at this content block.

                      - `defer_loading: optional boolean`

                        If true, tool will not be included in initial system prompt. Only loaded when returned via tool_reference from tool search.

                      - `input_examples: optional array of map[unknown]`

                      - `strict: optional boolean`

                        When true, guarantees schema validation on tool names and inputs

                    - `BetaToolComputerUse20251124 object`

                      - `type: "computer_20251124"`

                      - `display_height_px: number`

                        The height of the display in pixels.

                        minimum: 1

                      - `display_width_px: number`

                        The width of the display in pixels.

                        minimum: 1

                      - `name: "computer"`

                        Name of the tool.

                        This is how the tool will be called by the model and in `tool_use` blocks.

                      - `allowed_callers: optional array of "direct" or "code_execution_20250825" or "code_execution_20260120" or "code_execution_20260521"`

                        - `"direct"`

                        - `"code_execution_20250825"`

                        - `"code_execution_20260120"`

                        - `"code_execution_20260521"`

                      - `cache_control: optional BetaCacheControlEphemeral or null`

                        Create a cache control breakpoint at this content block.

                      - `defer_loading: optional boolean`

                        If true, tool will not be included in initial system prompt. Only loaded when returned via tool_reference from tool search.

                      - `display_number: optional number or null`

                        The X11 display number (e.g. 0, 1) for the display.

                        minimum: 0

                      - `enable_zoom: optional boolean`

                        Whether to enable an action to take a zoomed-in screenshot of the screen.

                      - `input_examples: optional array of map[unknown]`

                      - `strict: optional boolean`

                        When true, guarantees schema validation on tool names and inputs

                    - `BetaComputerToolset20260801 object`

                      The computer toolset: a single `tools[]` entry (carrying no
                      `name`) that declares the computer tool family. The model is
                      served the family's tool with any members disabled via `configs`
                      removed from its schema. Every member is enabled by default, zoom
                      included. The single-tool options `display_number` and
                      `enable_zoom` are not fields of a toolset entry — it carries only
                      `type`, `configs`, and `cache_control`; zoom is controlled
                      via `configs.zoom.enabled`.

                      - `type: "computer_toolset_20260801"`

                      - `cache_control: optional BetaCacheControlEphemeral or null`

                        Create a cache control breakpoint at this content block.

                      - `configs: optional BetaComputerToolsetConfigs or null`

                        Sparse per-member overrides, keyed by member name. Absent, null, and {} are equivalent; a member's defaults apply wherever its key is absent.

                        - `type: optional BetaComputerTypeConfig or null`

                          `type`'s config overrides.

                          - `defer_loading: optional boolean or null`

                            Defer loading for this member. Must resolve to the same value on every enabled member of the toolset.

                          - `enabled: optional boolean or null`

                            Whether this member is offered to the model. Default is per member, per the toolset's documentation. A member whose enabled resolves false is withheld from the served schema.

                        - `cursor_position: optional BetaComputerCursorPositionConfig or null`

                          `cursor_position`'s config overrides.

                          - `defer_loading: optional boolean or null`

                            Defer loading for this member. Must resolve to the same value on every enabled member of the toolset.

                          - `enabled: optional boolean or null`

                            Whether this member is offered to the model. Default is per member, per the toolset's documentation. A member whose enabled resolves false is withheld from the served schema.

                        - `double_click: optional BetaComputerDoubleClickConfig or null`

                          `double_click`'s config overrides.

                          - `defer_loading: optional boolean or null`

                            Defer loading for this member. Must resolve to the same value on every enabled member of the toolset.

                          - `enabled: optional boolean or null`

                            Whether this member is offered to the model. Default is per member, per the toolset's documentation. A member whose enabled resolves false is withheld from the served schema.

                        - `hold_key: optional BetaComputerHoldKeyConfig or null`

                          `hold_key`'s config overrides.

                          - `defer_loading: optional boolean or null`

                            Defer loading for this member. Must resolve to the same value on every enabled member of the toolset.

                          - `enabled: optional boolean or null`

                            Whether this member is offered to the model. Default is per member, per the toolset's documentation. A member whose enabled resolves false is withheld from the served schema.

                        - `key: optional BetaComputerKeyConfig or null`

                          `key`'s config overrides.

                          - `defer_loading: optional boolean or null`

                            Defer loading for this member. Must resolve to the same value on every enabled member of the toolset.

                          - `enabled: optional boolean or null`

                            Whether this member is offered to the model. Default is per member, per the toolset's documentation. A member whose enabled resolves false is withheld from the served schema.

                        - `left_click: optional BetaComputerLeftClickConfig or null`

                          `left_click`'s config overrides.

                          - `defer_loading: optional boolean or null`

                            Defer loading for this member. Must resolve to the same value on every enabled member of the toolset.

                          - `enabled: optional boolean or null`

                            Whether this member is offered to the model. Default is per member, per the toolset's documentation. A member whose enabled resolves false is withheld from the served schema.

                        - `left_click_drag: optional BetaComputerLeftClickDragConfig or null`

                          `left_click_drag`'s config overrides.

                          - `defer_loading: optional boolean or null`

                            Defer loading for this member. Must resolve to the same value on every enabled member of the toolset.

                          - `enabled: optional boolean or null`

                            Whether this member is offered to the model. Default is per member, per the toolset's documentation. A member whose enabled resolves false is withheld from the served schema.

                        - `left_mouse_down: optional BetaComputerLeftMouseDownConfig or null`

                          `left_mouse_down`'s config overrides.

                          - `defer_loading: optional boolean or null`

                            Defer loading for this member. Must resolve to the same value on every enabled member of the toolset.

                          - `enabled: optional boolean or null`

                            Whether this member is offered to the model. Default is per member, per the toolset's documentation. A member whose enabled resolves false is withheld from the served schema.

                        - `left_mouse_up: optional BetaComputerLeftMouseUpConfig or null`

                          `left_mouse_up`'s config overrides.

                          - `defer_loading: optional boolean or null`

                            Defer loading for this member. Must resolve to the same value on every enabled member of the toolset.

                          - `enabled: optional boolean or null`

                            Whether this member is offered to the model. Default is per member, per the toolset's documentation. A member whose enabled resolves false is withheld from the served schema.

                        - `middle_click: optional BetaComputerMiddleClickConfig or null`

                          `middle_click`'s config overrides.

                          - `defer_loading: optional boolean or null`

                            Defer loading for this member. Must resolve to the same value on every enabled member of the toolset.

                          - `enabled: optional boolean or null`

                            Whether this member is offered to the model. Default is per member, per the toolset's documentation. A member whose enabled resolves false is withheld from the served schema.

                        - `mouse_move: optional BetaComputerMouseMoveConfig or null`

                          `mouse_move`'s config overrides.

                          - `defer_loading: optional boolean or null`

                            Defer loading for this member. Must resolve to the same value on every enabled member of the toolset.

                          - `enabled: optional boolean or null`

                            Whether this member is offered to the model. Default is per member, per the toolset's documentation. A member whose enabled resolves false is withheld from the served schema.

                        - `right_click: optional BetaComputerRightClickConfig or null`

                          `right_click`'s config overrides.

                          - `defer_loading: optional boolean or null`

                            Defer loading for this member. Must resolve to the same value on every enabled member of the toolset.

                          - `enabled: optional boolean or null`

                            Whether this member is offered to the model. Default is per member, per the toolset's documentation. A member whose enabled resolves false is withheld from the served schema.

                        - `screenshot: optional BetaComputerScreenshotConfig or null`

                          `screenshot`'s config overrides.

                          - `defer_loading: optional boolean or null`

                            Defer loading for this member. Must resolve to the same value on every enabled member of the toolset.

                          - `enabled: optional boolean or null`

                            Whether this member is offered to the model. Default is per member, per the toolset's documentation. A member whose enabled resolves false is withheld from the served schema.

                        - `scroll: optional BetaComputerScrollConfig or null`

                          `scroll`'s config overrides.

                          - `defer_loading: optional boolean or null`

                            Defer loading for this member. Must resolve to the same value on every enabled member of the toolset.

                          - `enabled: optional boolean or null`

                            Whether this member is offered to the model. Default is per member, per the toolset's documentation. A member whose enabled resolves false is withheld from the served schema.

                        - `triple_click: optional BetaComputerTripleClickConfig or null`

                          `triple_click`'s config overrides.

                          - `defer_loading: optional boolean or null`

                            Defer loading for this member. Must resolve to the same value on every enabled member of the toolset.

                          - `enabled: optional boolean or null`

                            Whether this member is offered to the model. Default is per member, per the toolset's documentation. A member whose enabled resolves false is withheld from the served schema.

                        - `wait: optional BetaComputerWaitConfig or null`

                          `wait`'s config overrides.

                          - `defer_loading: optional boolean or null`

                            Defer loading for this member. Must resolve to the same value on every enabled member of the toolset.

                          - `enabled: optional boolean or null`

                            Whether this member is offered to the model. Default is per member, per the toolset's documentation. A member whose enabled resolves false is withheld from the served schema.

                        - `zoom: optional BetaComputerZoomConfig or null`

                          `zoom`'s config overrides.

                          - `defer_loading: optional boolean or null`

                            Defer loading for this member. Must resolve to the same value on every enabled member of the toolset.

                          - `enabled: optional boolean or null`

                            Whether this member is offered to the model. Default is per member, per the toolset's documentation. A member whose enabled resolves false is withheld from the served schema.

                    - `BetaToolTextEditor20250124 object`

                      - `type: "text_editor_20250124"`

                      - `name: "str_replace_editor"`

                        Name of the tool.

                        This is how the tool will be called by the model and in `tool_use` blocks.

                      - `allowed_callers: optional array of "direct" or "code_execution_20250825" or "code_execution_20260120" or "code_execution_20260521"`

                        - `"direct"`

                        - `"code_execution_20250825"`

                        - `"code_execution_20260120"`

                        - `"code_execution_20260521"`

                      - `cache_control: optional BetaCacheControlEphemeral or null`

                        Create a cache control breakpoint at this content block.

                      - `defer_loading: optional boolean`

                        If true, tool will not be included in initial system prompt. Only loaded when returned via tool_reference from tool search.

                      - `input_examples: optional array of map[unknown]`

                      - `strict: optional boolean`

                        When true, guarantees schema validation on tool names and inputs

                    - `BetaToolTextEditor20250429 object`

                      - `type: "text_editor_20250429"`

                      - `name: "str_replace_based_edit_tool"`

                        Name of the tool.

                        This is how the tool will be called by the model and in `tool_use` blocks.

                      - `allowed_callers: optional array of "direct" or "code_execution_20250825" or "code_execution_20260120" or "code_execution_20260521"`

                        - `"direct"`

                        - `"code_execution_20250825"`

                        - `"code_execution_20260120"`

                        - `"code_execution_20260521"`

                      - `cache_control: optional BetaCacheControlEphemeral or null`

                        Create a cache control breakpoint at this content block.

                      - `defer_loading: optional boolean`

                        If true, tool will not be included in initial system prompt. Only loaded when returned via tool_reference from tool search.

                      - `input_examples: optional array of map[unknown]`

                      - `strict: optional boolean`

                        When true, guarantees schema validation on tool names and inputs

                    - `BetaToolTextEditor20250728 object`

                      - `type: "text_editor_20250728"`

                      - `name: "str_replace_based_edit_tool"`

                        Name of the tool.

                        This is how the tool will be called by the model and in `tool_use` blocks.

                      - `allowed_callers: optional array of "direct" or "code_execution_20250825" or "code_execution_20260120" or "code_execution_20260521"`

                        - `"direct"`

                        - `"code_execution_20250825"`

                        - `"code_execution_20260120"`

                        - `"code_execution_20260521"`

                      - `cache_control: optional BetaCacheControlEphemeral or null`

                        Create a cache control breakpoint at this content block.

                      - `defer_loading: optional boolean`

                        If true, tool will not be included in initial system prompt. Only loaded when returned via tool_reference from tool search.

                      - `input_examples: optional array of map[unknown]`

                      - `max_characters: optional number or null`

                        Maximum number of characters to display when viewing a file. If not specified, defaults to displaying the full file.

                        minimum: 1

                      - `strict: optional boolean`

                        When true, guarantees schema validation on tool names and inputs

                    - `BetaWebSearchTool20250305 object`

                      - `type: "web_search_20250305"`

                      - `name: "web_search"`

                        Name of the tool.

                        This is how the tool will be called by the model and in `tool_use` blocks.

                      - `allowed_callers: optional array of "direct" or "code_execution_20250825" or "code_execution_20260120" or "code_execution_20260521"`

                        - `"direct"`

                        - `"code_execution_20250825"`

                        - `"code_execution_20260120"`

                        - `"code_execution_20260521"`

                      - `allowed_domains: optional array of string or null`

                        If provided, only these domains will be included in results. Cannot be used alongside `blocked_domains`.

                      - `blocked_domains: optional array of string or null`

                        If provided, these domains will never appear in results. Cannot be used alongside `allowed_domains`.

                      - `cache_control: optional BetaCacheControlEphemeral or null`

                        Create a cache control breakpoint at this content block.

                      - `defer_loading: optional boolean`

                        If true, tool will not be included in initial system prompt. Only loaded when returned via tool_reference from tool search.

                      - `max_uses: optional number or null`

                        Maximum number of times the tool can be used in the API request.

                        minimum: 1

                      - `strict: optional boolean`

                        When true, guarantees schema validation on tool names and inputs

                      - `user_location: optional BetaUserLocation or null`

                        Parameters for the user's location. Used to provide more relevant search results.

                        - `type: "approximate"`

                        - `city: optional string or null`

                          The city of the user.

                          minLength: 1, maxLength: 255

                        - `country: optional string or null`

                          The two letter [ISO country code](https://en.wikipedia.org/wiki/ISO_3166-1_alpha-2) of the user.

                          minLength: 2, maxLength: 2

                        - `region: optional string or null`

                          The region of the user.

                          minLength: 1, maxLength: 255

                        - `timezone: optional string or null`

                          The [IANA timezone](https://nodatime.org/TimeZones) of the user.

                          minLength: 1, maxLength: 255

                    - `BetaWebFetchTool20250910 object`

                      - `type: "web_fetch_20250910"`

                      - `name: "web_fetch"`

                        Name of the tool.

                        This is how the tool will be called by the model and in `tool_use` blocks.

                      - `allowed_callers: optional array of "direct" or "code_execution_20250825" or "code_execution_20260120" or "code_execution_20260521"`

                        - `"direct"`

                        - `"code_execution_20250825"`

                        - `"code_execution_20260120"`

                        - `"code_execution_20260521"`

                      - `allowed_domains: optional array of string or null`

                        List of domains to allow fetching from

                      - `blocked_domains: optional array of string or null`

                        List of domains to block fetching from

                      - `cache_control: optional BetaCacheControlEphemeral or null`

                        Create a cache control breakpoint at this content block.

                      - `citations: optional BetaCitationsConfigParam or null`

                        Citations configuration for fetched documents. Citations are disabled by default.

                      - `defer_loading: optional boolean`

                        If true, tool will not be included in initial system prompt. Only loaded when returned via tool_reference from tool search.

                      - `max_content_tokens: optional number or null`

                        Maximum number of tokens used by including web page text content in the context. The limit is approximate and does not apply to binary content such as PDFs.

                        minimum: 1

                      - `max_uses: optional number or null`

                        Maximum number of times the tool can be used in the API request.

                        minimum: 1

                      - `strict: optional boolean`

                        When true, guarantees schema validation on tool names and inputs

                      - `url_sources: optional BetaWebFetchURLSources or null`

                        Which sources contribute to the set of URLs the tool may fetch. Omitted means every source.

                        - `client_tool_results: optional BetaWebFetchURLSourceAll or BetaWebFetchURLSourceNone or BetaWebFetchURLSourceOnly or BetaWebFetchURLSourceExcept`

                          Which client tools' results contribute fetchable URLs: "all", "none", or an only or except list of client tool names from tools[].

                          - `BetaWebFetchURLSourceAll object`

                            The `url_sources` variant under which a source contributes in
                            full: every result of the tool filter's source, or all user input.

                            - `type: "all"`

                          - `BetaWebFetchURLSourceNone object`

                            The `url_sources` variant under which a source contributes nothing:
                            no result of the tool filter's source, or no user input.

                            - `type: "none"`

                          - `BetaWebFetchURLSourceOnly object`

                            The tool filter variant under which only the named tools' results
                            contribute.

                            - `type: "only"`

                            - `tools: array of BetaWebFetchURLSourceToolReference`

                              - `type: "tool_reference"`

                              - `name: string`

                          - `BetaWebFetchURLSourceExcept object`

                            The tool filter variant under which every result but the named
                            tools' contributes.

                            - `type: "except"`

                            - `tools: array of BetaWebFetchURLSourceToolReference`

                              - `type: "tool_reference"`

                              - `name: string`

                        - `server_tool_results: optional BetaWebFetchURLSourceAll or BetaWebFetchURLSourceNone or BetaWebFetchURLSourceOnly or BetaWebFetchURLSourceExcept`

                          Which server tools' results contribute fetchable URLs: "all", "none", or an only or except list of server tool names from tools[]; only web_search and web_fetch results ever contribute.

                          - `BetaWebFetchURLSourceAll object`

                            The `url_sources` variant under which a source contributes in
                            full: every result of the tool filter's source, or all user input.

                          - `BetaWebFetchURLSourceNone object`

                            The `url_sources` variant under which a source contributes nothing:
                            no result of the tool filter's source, or no user input.

                          - `BetaWebFetchURLSourceOnly object`

                            The tool filter variant under which only the named tools' results
                            contribute.

                          - `BetaWebFetchURLSourceExcept object`

                            The tool filter variant under which every result but the named
                            tools' contributes.

                        - `user_input: optional BetaWebFetchURLSourceAll or BetaWebFetchURLSourceNone`

                          Whether URLs in user messages are fetchable: "all" or "none".

                          - `BetaWebFetchURLSourceAll object`

                            The `url_sources` variant under which a source contributes in
                            full: every result of the tool filter's source, or all user input.

                          - `BetaWebFetchURLSourceNone object`

                            The `url_sources` variant under which a source contributes nothing:
                            no result of the tool filter's source, or no user input.

                    - `BetaWebSearchTool20260209 object`

                      - `type: "web_search_20260209"`

                      - `name: "web_search"`

                        Name of the tool.

                        This is how the tool will be called by the model and in `tool_use` blocks.

                      - `allowed_callers: optional array of "direct" or "code_execution_20250825" or "code_execution_20260120" or "code_execution_20260521"`

                        - `"direct"`

                        - `"code_execution_20250825"`

                        - `"code_execution_20260120"`

                        - `"code_execution_20260521"`

                      - `allowed_domains: optional array of string or null`

                        If provided, only these domains will be included in results. Cannot be used alongside `blocked_domains`.

                      - `blocked_domains: optional array of string or null`

                        If provided, these domains will never appear in results. Cannot be used alongside `allowed_domains`.

                      - `cache_control: optional BetaCacheControlEphemeral or null`

                        Create a cache control breakpoint at this content block.

                      - `defer_loading: optional boolean`

                        If true, tool will not be included in initial system prompt. Only loaded when returned via tool_reference from tool search.

                      - `max_uses: optional number or null`

                        Maximum number of times the tool can be used in the API request.

                        minimum: 1

                      - `strict: optional boolean`

                        When true, guarantees schema validation on tool names and inputs

                      - `user_location: optional BetaUserLocation or null`

                        Parameters for the user's location. Used to provide more relevant search results.

                    - `BetaWebFetchTool20260209 object`

                      - `type: "web_fetch_20260209"`

                      - `name: "web_fetch"`

                        Name of the tool.

                        This is how the tool will be called by the model and in `tool_use` blocks.

                      - `allowed_callers: optional array of "direct" or "code_execution_20250825" or "code_execution_20260120" or "code_execution_20260521"`

                        - `"direct"`

                        - `"code_execution_20250825"`

                        - `"code_execution_20260120"`

                        - `"code_execution_20260521"`

                      - `allowed_domains: optional array of string or null`

                        List of domains to allow fetching from

                      - `blocked_domains: optional array of string or null`

                        List of domains to block fetching from

                      - `cache_control: optional BetaCacheControlEphemeral or null`

                        Create a cache control breakpoint at this content block.

                      - `citations: optional BetaCitationsConfigParam or null`

                        Citations configuration for fetched documents. Citations are disabled by default.

                      - `defer_loading: optional boolean`

                        If true, tool will not be included in initial system prompt. Only loaded when returned via tool_reference from tool search.

                      - `max_content_tokens: optional number or null`

                        Maximum number of tokens used by including web page text content in the context. The limit is approximate and does not apply to binary content such as PDFs.

                        minimum: 1

                      - `max_uses: optional number or null`

                        Maximum number of times the tool can be used in the API request.

                        minimum: 1

                      - `strict: optional boolean`

                        When true, guarantees schema validation on tool names and inputs

                      - `url_sources: optional BetaWebFetchURLSources or null`

                        Which sources contribute to the set of URLs the tool may fetch. Omitted means every source.

                    - `BetaWebFetchTool20260309 object`

                      Web fetch tool with use_cache parameter for bypassing cached content.

                      - `type: "web_fetch_20260309"`

                      - `name: "web_fetch"`

                        Name of the tool.

                        This is how the tool will be called by the model and in `tool_use` blocks.

                      - `allowed_callers: optional array of "direct" or "code_execution_20250825" or "code_execution_20260120" or "code_execution_20260521"`

                        - `"direct"`

                        - `"code_execution_20250825"`

                        - `"code_execution_20260120"`

                        - `"code_execution_20260521"`

                      - `allowed_domains: optional array of string or null`

                        List of domains to allow fetching from

                      - `blocked_domains: optional array of string or null`

                        List of domains to block fetching from

                      - `cache_control: optional BetaCacheControlEphemeral or null`

                        Create a cache control breakpoint at this content block.

                      - `citations: optional BetaCitationsConfigParam or null`

                        Citations configuration for fetched documents. Citations are disabled by default.

                      - `defer_loading: optional boolean`

                        If true, tool will not be included in initial system prompt. Only loaded when returned via tool_reference from tool search.

                      - `max_content_tokens: optional number or null`

                        Maximum number of tokens used by including web page text content in the context. The limit is approximate and does not apply to binary content such as PDFs.

                        minimum: 1

                      - `max_uses: optional number or null`

                        Maximum number of times the tool can be used in the API request.

                        minimum: 1

                      - `strict: optional boolean`

                        When true, guarantees schema validation on tool names and inputs

                      - `url_sources: optional BetaWebFetchURLSources or null`

                        Which sources contribute to the set of URLs the tool may fetch. Omitted means every source.

                      - `use_cache: optional boolean`

                        Whether to use cached content. Set to false to bypass the cache and fetch fresh content. Only set to false when the user explicitly requests fresh content or when fetching rapidly-changing sources.

                    - `BetaWebSearchTool20260318 object`

                      - `type: "web_search_20260318"`

                      - `name: "web_search"`

                        Name of the tool.

                        This is how the tool will be called by the model and in `tool_use` blocks.

                      - `allowed_callers: optional array of "direct" or "code_execution_20250825" or "code_execution_20260120" or "code_execution_20260521"`

                        - `"direct"`

                        - `"code_execution_20250825"`

                        - `"code_execution_20260120"`

                        - `"code_execution_20260521"`

                      - `allowed_domains: optional array of string or null`

                        If provided, only these domains will be included in results. Cannot be used alongside `blocked_domains`.

                      - `blocked_domains: optional array of string or null`

                        If provided, these domains will never appear in results. Cannot be used alongside `allowed_domains`.

                      - `cache_control: optional BetaCacheControlEphemeral or null`

                        Create a cache control breakpoint at this content block.

                      - `defer_loading: optional boolean`

                        If true, tool will not be included in initial system prompt. Only loaded when returned via tool_reference from tool search.

                      - `max_uses: optional number or null`

                        Maximum number of times the tool can be used in the API request.

                        minimum: 1

                      - `response_inclusion: optional "full" or "excluded"`

                        How this tool's result blocks appear in the API response when the result was consumed by a completed code_execution call in the same turn. 'full' returns the complete content (default). 'excluded' drops the nested server_tool_use and result block pair entirely. Results from direct calls, or from code_execution calls that paused before completing, are always returned in full so they can be sent back on the next turn.

                        - `"full"`

                        - `"excluded"`

                      - `strict: optional boolean`

                        When true, guarantees schema validation on tool names and inputs

                      - `user_location: optional BetaUserLocation or null`

                        Parameters for the user's location. Used to provide more relevant search results.

                    - `BetaWebFetchTool20260318 object`

                      - `type: "web_fetch_20260318"`

                      - `name: "web_fetch"`

                        Name of the tool.

                        This is how the tool will be called by the model and in `tool_use` blocks.

                      - `allowed_callers: optional array of "direct" or "code_execution_20250825" or "code_execution_20260120" or "code_execution_20260521"`

                        - `"direct"`

                        - `"code_execution_20250825"`

                        - `"code_execution_20260120"`

                        - `"code_execution_20260521"`

                      - `allowed_domains: optional array of string or null`

                        List of domains to allow fetching from

                      - `blocked_domains: optional array of string or null`

                        List of domains to block fetching from

                      - `cache_control: optional BetaCacheControlEphemeral or null`

                        Create a cache control breakpoint at this content block.

                      - `citations: optional BetaCitationsConfigParam or null`

                        Citations configuration for fetched documents. Citations are disabled by default.

                      - `defer_loading: optional boolean`

                        If true, tool will not be included in initial system prompt. Only loaded when returned via tool_reference from tool search.

                      - `max_content_tokens: optional number or null`

                        Maximum number of tokens used by including web page text content in the context. The limit is approximate and does not apply to binary content such as PDFs.

                        minimum: 1

                      - `max_uses: optional number or null`

                        Maximum number of times the tool can be used in the API request.

                        minimum: 1

                      - `response_inclusion: optional "full" or "excluded"`

                        How this tool's result blocks appear in the API response when the result was consumed by a completed code_execution call in the same turn. 'full' returns the complete content (default). 'excluded' drops the nested server_tool_use and result block pair entirely. Results from direct calls, or from code_execution calls that paused before completing, are always returned in full so they can be sent back on the next turn.

                        - `"full"`

                        - `"excluded"`

                      - `strict: optional boolean`

                        When true, guarantees schema validation on tool names and inputs

                      - `url_sources: optional BetaWebFetchURLSources or null`

                        Which sources contribute to the set of URLs the tool may fetch. Omitted means every source.

                      - `use_cache: optional boolean`

                        Whether to use cached content. Set to false to bypass the cache and fetch fresh content. Only set to false when the user explicitly requests fresh content or when fetching rapidly-changing sources.

                    - `BetaAdvisorTool20260301 object`

                      - `type: "advisor_20260301"`

                      - `model: Model`

                        The model that will complete your prompt.

                        See [models](https://docs.anthropic.com/en/docs/models-overview) for additional details and options.

                        - `"claude-opus-5-6"`

                          Powerful intelligence for coding, knowledge work, and long-running agents

                        - `"claude-sonnet-5-6"`

                          Efficient model for coding and agents

                        - `"claude-fable-5-2"`

                          Built for the most ambitious work in coding, enterprise workflows, and the sciences

                        - `"claude-mythos-5-2"`

                          Built for the most demanding cybersecurity and life sciences research, available through verification programs

                        - `"claude-haiku-5-5"`

                          Fastest model for high-volume, real-time tasks

                        - `"claude-sonnet-5-5"`

                          Efficient model for coding and agents

                        - `"claude-fable-5-1"`

                          Frontier intelligence for ambitious tasks across coding, scientific discovery, and enterprise workflows

                        - `"claude-opus-5-5"`

                          Powerful intelligence for coding, knowledge work, and long-running agents

                        - `"claude-mythos-5-1"`

                          Our most capable model for cybersecurity and biology research, available through trusted access programs

                        - `"claude-sonnet-5"`

                          Efficient model for coding and agents

                        - `"claude-fable-5"`

                          Next generation of intelligence for the hardest knowledge work and coding problems

                        - `"claude-mythos-5"`

                          Most capable model for cybersecurity and biology research

                        - `"claude-opus-5"`

                          Powerful intelligence for long-running agents and coding

                        - `"claude-opus-4-8"`

                          Powerful intelligence for long-running agents and coding

                        - `"claude-opus-4-7"`

                          Powerful intelligence for long-running agents and coding

                        - `"claude-opus-4-6"`

                          Powerful intelligence for long-running agents and coding

                        - `"claude-sonnet-4-6"`

                          Best combination of speed and intelligence

                        - `"claude-haiku-4-5"`

                        - `"claude-haiku-4-5-20251001"`

                        - `"claude-opus-4-5"`

                          **Deprecated**: Will reach end-of-life on January 22, 2027. Please migrate to claude-opus-5-5. Visit https://docs.anthropic.com/en/docs/resources/model-deprecations for more information.

                          Powerful intelligence for long-running agents and coding

                        - `"claude-opus-4-5-20251101"`

                          **Deprecated**: Will reach end-of-life on January 22, 2027. Please migrate to claude-opus-5-5. Visit https://docs.anthropic.com/en/docs/resources/model-deprecations for more information.

                          Powerful intelligence for long-running agents and coding

                        - `string`

                      - `name: "advisor"`

                        Name of the tool.

                        This is how the tool will be called by the model and in `tool_use` blocks.

                      - `allowed_callers: optional array of "direct" or "code_execution_20250825" or "code_execution_20260120" or "code_execution_20260521"`

                        - `"direct"`

                        - `"code_execution_20250825"`

                        - `"code_execution_20260120"`

                        - `"code_execution_20260521"`

                      - `cache_control: optional BetaCacheControlEphemeral or null`

                        Create a cache control breakpoint at this content block.

                      - `caching: optional BetaCacheControlEphemeral or null`

                        Caching for the advisor's own prompt. When set, each advisor call writes a cache entry at the given TTL so subsequent calls in the same conversation read the stable prefix. When omitted, the advisor prompt is not cached.

                      - `defer_loading: optional boolean`

                        If true, tool will not be included in initial system prompt. Only loaded when returned via tool_reference from tool search.

                      - `max_tokens: optional number or null`

                        Bounds the advisor's total output (thinking + text) per call. When the advisor hits this cap, the returned advisor_result or advisor_redacted_result block carries stop_reason='max_tokens', and a truncation note is appended to the advice text the worker model sees (inside the encrypted blob in redacted mode). When set, the API also passes the advisor its remaining-token budget, so the advisor shapes its output toward the cap. When omitted, the advisor model's default output cap applies and the API doesn't pass a budget.

                        minimum: 1024

                      - `max_uses: optional number or null`

                        Maximum number of times the tool can be used in the API request.

                        minimum: 1

                      - `strict: optional boolean`

                        When true, guarantees schema validation on tool names and inputs

                    - `BetaToolSearchToolBM25_20251119 object`

                      - `type: "tool_search_tool_bm25_20251119" or "tool_search_tool_bm25"`

                        - `"tool_search_tool_bm25_20251119"`

                        - `"tool_search_tool_bm25"`

                      - `name: "tool_search_tool_bm25"`

                        Name of the tool.

                        This is how the tool will be called by the model and in `tool_use` blocks.

                      - `allowed_callers: optional array of "direct" or "code_execution_20250825" or "code_execution_20260120" or "code_execution_20260521"`

                        - `"direct"`

                        - `"code_execution_20250825"`

                        - `"code_execution_20260120"`

                        - `"code_execution_20260521"`

                      - `cache_control: optional BetaCacheControlEphemeral or null`

                        Create a cache control breakpoint at this content block.

                      - `defer_loading: optional boolean`

                        If true, tool will not be included in initial system prompt. Only loaded when returned via tool_reference from tool search.

                      - `strict: optional boolean`

                        When true, guarantees schema validation on tool names and inputs

                    - `BetaToolSearchToolRegex20251119 object`

                      - `type: "tool_search_tool_regex_20251119" or "tool_search_tool_regex"`

                        - `"tool_search_tool_regex_20251119"`

                        - `"tool_search_tool_regex"`

                      - `name: "tool_search_tool_regex"`

                        Name of the tool.

                        This is how the tool will be called by the model and in `tool_use` blocks.

                      - `allowed_callers: optional array of "direct" or "code_execution_20250825" or "code_execution_20260120" or "code_execution_20260521"`

                        - `"direct"`

                        - `"code_execution_20250825"`

                        - `"code_execution_20260120"`

                        - `"code_execution_20260521"`

                      - `cache_control: optional BetaCacheControlEphemeral or null`

                        Create a cache control breakpoint at this content block.

                      - `defer_loading: optional boolean`

                        If true, tool will not be included in initial system prompt. Only loaded when returned via tool_reference from tool search.

                      - `strict: optional boolean`

                        When true, guarantees schema validation on tool names and inputs

                    - `BetaMCPToolset object`

                      Configuration for a group of tools from an MCP server.

                      Allows configuring enabled status and defer_loading for all tools
                      from an MCP server, with optional per-tool overrides.

                      - `type: "mcp_toolset"`

                      - `mcp_server_name: string`

                        Name of the MCP server to configure tools for

                        minLength: 1, maxLength: 255

                      - `cache_control: optional BetaCacheControlEphemeral or null`

                        Create a cache control breakpoint at this content block.

                      - `configs: optional map[BetaMCPToolConfig] or null`

                        Configuration overrides for specific tools, keyed by tool name

                        - `defer_loading: optional boolean`

                        - `enabled: optional boolean`

                      - `default_config: optional BetaMCPToolDefaultConfig`

                        Default configuration applied to all tools from this server

                        - `defer_loading: optional boolean`

                        - `enabled: optional boolean`

                      - `tools: optional array of BetaMCPToolParam or null`

                        The server's tool listing, pinned: when present, the server is not asked for its tools before sampling and exactly these entries, with `default_config` and `configs` applied, are the toolset's tools. Copy it from the `mcp_tool_listing` block of an earlier response.

                        - `input_schema: map[unknown]`

                          The tool's input schema as the MCP server lists it, verbatim.

                        - `name: string`

                          The tool's name as the MCP server lists it (not prefixed with the server name).

                          minLength: 1

                        - `description: optional string or null`

                          The tool's description as the MCP server lists it.

                    - `BetaWaitTool20261101 object`

                      The tool that the model calls when it has nothing to do until a running
                      tool call has a result.

                      Declare it from the first request of a conversation, so that `tools` does not
                      change midway. A request must declare it once `messages` holds a `tool_result`
                      whose `status` is `running`, or a later result for the same call.

                      The API does not wait. After a `wait` call, send your next request when a
                      result is ready, or when any `timeout_seconds` in the `wait` call's input or
                      your `max_wait_seconds` has passed. In that request, answer the `wait` call
                      with a `tool_result` of its own, and send each ready result as a `tool_result`
                      with the `tool_use_id` of the call that it belongs to.

                      - `type: "wait_20261101"`

                      - `name: "wait"`

                        Name of the tool.

                        This is how the tool will be called by the model and in `tool_use` blocks.

                      - `cache_control: optional BetaCacheControlEphemeral or null`

                        Create a cache control breakpoint at this content block.

                      - `max_wait_seconds: optional number`

                        The longest that one wait may last, in seconds. The model is told this limit. The API does not enforce it, so your code must end the wait.

                        minimum: 1, maximum: 86400

              - `cache_control: optional BetaCacheControlEphemeral or null`

                Create a cache control breakpoint at this content block.

            - `BetaRequestToolRemovalBlock object`

              Mid-conversation directive to withdraw a tool.

              `tool` references a tool (or MCP toolset) by name: one declared in the
              request's `tools` or defined earlier in `messages`. It is no longer
              offered to the model from this point in the conversation onward.

              - `type: "tool_removal"`

              - `tool: BetaToolChangeToolReference or BetaToolChangeMCPToolReference or BetaToolChangeMCPToolsetReference`

                - `BetaToolChangeToolReference object`

                  Reference to a single tool, by the name the model uses to call it: a
                  tool declared in `tools` or defined by an earlier `tool_addition`
                  block. Does not accept the composed `{server}_{name}` form the server
                  assigns to MCP-resolved tools; use `mcp_tool_reference` or
                  `mcp_toolset_reference` for those.

                - `BetaToolChangeMCPToolReference object`

                  Reference to a single MCP tool by its server and remote name; the
                  same `server_name`/`name` pair `mcp_tool_use` carries.

                - `BetaToolChangeMCPToolsetReference object`

                  Reference to every tool in the named MCP server's toolset.

              - `cache_control: optional BetaCacheControlEphemeral or null`

                Create a cache control breakpoint at this content block.

        - `BetaRequestToolAdditionBlock object`

          Mid-conversation directive to make a tool available.

          `tool` is a reference to a tool (or MCP toolset) declared in the
          request's `tools`. Under the `inline-tools-2026-09-15` beta it may
          instead be a reference to a tool defined earlier in `messages`, or a
          `tool_definition` object that carries an inline tool definition in
          `definition` (the same object a `tools` entry holds). An `mcp_toolset`
          definition also requires `mcp-client-2026-09-15` or a later MCP beta. The tool is
          offered to the model from this point in the conversation onward.

        - `BetaRequestToolRemovalBlock object`

          Mid-conversation directive to withdraw a tool.

          `tool` references a tool (or MCP toolset) by name: one declared in the
          request's `tools` or defined earlier in `messages`. It is no longer
          offered to the model from this point in the conversation onward.

        - `BetaMCPToolListingBlockParam object`

          The tool listing an MCP server returned while an earlier response was
          produced, as that response carried it. Send the assistant message back
          unchanged, this block included, and the server uses this listing for the
          matching `mcp_toolset` instead of asking the MCP server again.

          - `type: "mcp_tool_listing"`

          - `mcp_server_name: string`

            The name of the MCP server this listing came from, as `mcp_servers` declares it.

            minLength: 1, maxLength: 255

          - `tools: array of BetaMCPToolParam`

            The server's tools, exactly as the response listed them.

            - `input_schema: map[unknown]`

              The tool's input schema as the MCP server lists it, verbatim.

            - `name: string`

              The tool's name as the MCP server lists it (not prefixed with the server name).

              minLength: 1

            - `description: optional string or null`

              The tool's description as the MCP server lists it.

        - `BetaFallbackBlockParam object`

          A `fallback` block echoed back from a prior response.

          Accepted in `messages[].content` and not rendered into the prompt; not
          validated against the request's `fallbacks` chain or top-level `model`.

          When you send the assistant turn back, keep this block in its
          original position. The block marks the boundary between content produced
          before and after a fallback hop, and the server relies on that boundary
          to validate the turn: when thinking runs flank the boundary, omitting
          the block merges them into one span the server cannot validate (the
          request is rejected), and moving it into the middle of a single run is
          likewise rejected; between non-thinking blocks the block's placement has
          no effect on thinking validation.

          Some blocks from before the turn's final `fallback` block must be left
          out when you send the turn back, and no `tool_result` is sent for a
          `tool_use` block you left out.

          See the [refusals and fallback guide](https://platform.claude.com/docs/en/build-with-claude/refusals-and-fallback?sdk=http#continuing-the-conversation) to learn which blocks to keep.

          - `type: "fallback"`

          - `from: BetaFallbackInfoParam`

            Identifies one hop of a fallback transition.

            - `model: Model`

              The model that will complete your prompt.

              See [models](https://docs.anthropic.com/en/docs/models-overview) for additional details and options.

          - `to: BetaFallbackInfoParam`

            Identifies one hop of a fallback transition.

          - `trigger: optional unknown`

            The response block's `trigger`, echoed verbatim. Accepted and ignored by the server; any object or `null` is allowed.

    - `role: "user"`

  - `BetaAssistantMessageParam object`

    - `content: BetaMessageContentParam`

    - `role: "assistant"`

  - `BetaSystemMessageParam object`

    - `role: "system"`

    - `clear_at: optional "next_user_message" or "never" or null`

      How long this system message's text stays in front of the model. `"never"` (the default) renders it on every request that includes it. `"next_user_message"` renders it only for the user turn it follows: once a later `role: "user"` message exists in `messages` the message stays in the array (send it unchanged) but is no longer shown to the model. Only permitted on `role: "system"` messages.

      - `"next_user_message"`

      - `"never"`

    - `content: optional string or array of BetaTextBlockParam or BetaRequestToolAdditionBlock or BetaRequestToolRemovalBlock`

      - `string`

      - `Blocks = array of BetaTextBlockParam or BetaRequestToolAdditionBlock or BetaRequestToolRemovalBlock`

        - `BetaTextBlockParam object`

        - `BetaRequestToolAdditionBlock object`

          Mid-conversation directive to make a tool available.

          `tool` is a reference to a tool (or MCP toolset) declared in the
          request's `tools`. Under the `inline-tools-2026-09-15` beta it may
          instead be a reference to a tool defined earlier in `messages`, or a
          `tool_definition` object that carries an inline tool definition in
          `definition` (the same object a `tools` entry holds). An `mcp_toolset`
          definition also requires `mcp-client-2026-09-15` or a later MCP beta. The tool is
          offered to the model from this point in the conversation onward.

        - `BetaRequestToolRemovalBlock object`

          Mid-conversation directive to withdraw a tool.

          `tool` references a tool (or MCP toolset) by name: one declared in the
          request's `tools` or defined earlier in `messages`. It is no longer
          offered to the model from this point in the conversation onward.

    - `output_config: optional BetaSystemMessageOutputConfig or null`

      Per-message output configuration on a role:"system" input message.

      Fields here apply per-turn; `format` remains top-level only. An
      empty `{}` is accepted on a message that carries content; a message
      with neither content nor output_config fields is rejected.

      - `effort: optional "low" or "medium" or "high" or 2 more or null`

        How much effort the model should put into its response. Higher effort levels may result in more thorough analysis but take longer.

        Valid values are `low`, `medium`, `high`, `xhigh`, or `max`.

        - `"low"`

        - `"medium"`

        - `"high"`

        - `"xhigh"`

        - `"max"`

- `model: Model`

  The model that will complete your prompt.

  See [models](https://docs.anthropic.com/en/docs/models-overview) for additional details and options.

- `billing_policy: optional BetaBillingPolicy or null`

  Declares which organization is billed when this body is sent to `/v1/messages`. Accepted here so that you can count the tokens of the exact body you will send, and otherwise ignored: counting tokens bills nobody, so no user profile is required.

  - `type: "billing_policy"`

  - `bill_to: optional BetaBillTo`

    Who is billed. `self`, the default, bills your organization, as if `billing_policy` were omitted. `user_profile` bills the customer behind the user profile the request names; if that customer has not linked an Anthropic organization to the profile, or has not allowed your organization to bill it, the request is rejected rather than billed to you.

    - `"self"`

    - `"user_profile"`

- `cache_control: optional BetaCacheControlEphemeral or null`

  Top-level cache control automatically applies a cache_control marker to the last cacheable block in the request.

- `compaction: optional BetaCompactionConfig or null`

  Compaction configuration.

  When set on `POST /v1/messages`, the request is a compaction request: the conversation in `messages` is summarized and the response holds only the resulting `compaction` block (`stop_reason` `"compaction"`), which later requests send first in `messages` in place of the messages it summarizes. `POST /v1/messages/count_tokens` accepts this parameter and ignores it: the count it returns is for the conversation in `messages` as sent. Cannot be combined with `context_management`.

  - `type: "summarize"`

  - `instructions: optional string or null`

    Replaces the server's default summarization prompt for this request. An empty or whitespace-only value counts as absent.

    maxLength: 16384

- `context_management: optional BetaContextManagementConfig or null`

  Context management configuration.

  This allows you to control how Claude manages context across multiple requests, such as whether to clear function results or not.

  - `edits: optional array of BetaClearToolUses20250919Edit or BetaClearThinking20251015Edit or BetaCompact20260112Edit`

    List of context management edits to apply

    - `BetaClearToolUses20250919Edit object`

      - `type: "clear_tool_uses_20250919"`

      - `clear_at_least: optional BetaInputTokensClearAtLeast or null`

        Minimum number of tokens that must be cleared when triggered. Context will only be modified if at least this many tokens can be removed.

        - `type: "input_tokens"`

        - `value: number`

          minimum: 0

      - `clear_tool_inputs: optional boolean or array of string or null`

        Whether to clear all tool inputs (bool) or specific tool inputs to clear (list)

        - `boolean`

        - `array of string`

      - `exclude_tools: optional array of string or null`

        Tool names whose uses are preserved from clearing

      - `keep: optional BetaToolUsesKeep`

        Number of tool uses to retain in the conversation

        - `type: "tool_uses"`

        - `value: number`

          minimum: 0

      - `trigger: optional BetaInputTokensTrigger or BetaToolUsesTrigger`

        Condition that triggers the context management strategy

        - `BetaInputTokensTrigger object`

          - `type: "input_tokens"`

          - `value: number`

            minimum: 1

        - `BetaToolUsesTrigger object`

          - `type: "tool_uses"`

          - `value: number`

            minimum: 1

    - `BetaClearThinking20251015Edit object`

      - `type: "clear_thinking_20251015"`

      - `keep: optional BetaThinkingTurns or BetaAllThinkingTurns or "all"`

        Number of most recent assistant turns to keep thinking blocks for. Older turns will have their thinking blocks removed.

        - `BetaThinkingTurns object`

          - `type: "thinking_turns"`

          - `value: number`

            minimum: 1

        - `BetaAllThinkingTurns object`

          - `type: "all"`

        - `"all"`

    - `BetaCompact20260112Edit object`

      Automatically compact older context when reaching the configured trigger threshold.

      - `type: "compact_20260112"`

      - `instructions: optional string or null`

        Additional instructions for summarization.

      - `pause_after_compaction: optional boolean`

        Whether to pause after compaction and return the compaction block to the user.

      - `trigger: optional BetaInputTokensTrigger or null`

        When to trigger compaction. Defaults to 150000 input tokens.

- `mcp_servers: optional array of BetaRequestMCPServerURLDefinition`

  MCP servers to be utilized in this request

  maxItems: 20

  - `type: "url"`

  - `name: string`

  - `url: string`

  - `authorization_token: optional string or null`

  - `tool_configuration: optional BetaRequestMCPServerToolConfiguration or null`

    - `allowed_tools: optional array of string or null`

    - `enabled: optional boolean or null`

- `output_config: optional BetaOutputConfig`

  Configuration options for the model's output, such as the output format.

  - `effort: optional "low" or "medium" or "high" or 2 more or null`

    How much effort the model should put into its response. Higher effort levels may result in more thorough analysis but take longer.

    Valid values are `low`, `medium`, `high`, `xhigh`, or `max`.

    - `"low"`

    - `"medium"`

    - `"high"`

    - `"xhigh"`

    - `"max"`

  - `format: optional BetaJSONOutputFormat or null`

    A schema to specify Claude's output format in responses. See [structured outputs](https://platform.claude.com/docs/en/build-with-claude/structured-outputs?sdk=http)

    - `type: "json_schema"`

    - `schema: map[unknown]`

      The JSON schema of the format

  - `task_budget: optional BetaTokenTaskBudget or null`

    Configuration for token budget tracking across contexts.

    - `type: "tokens"`

      The budget type. Currently only 'tokens' is supported.

    - `total: number`

      Total token budget across all contexts in the session.

      minimum: 1024

    - `remaining: optional number or null`

      Remaining tokens in the budget. Use this to track usage across contexts when implementing compaction client-side. Defaults to total if not provided.

      minimum: 0

- `resumption: optional BetaResumptionParam or null`

  Accepted here so that you can count the request that continues a paused turn. The request must match the paused request in the fields that this endpoint accepts. The block that the token stands for is counted. Counting does not use the token up.

  - `BetaResumptionEnabled object`

    Pause the turn at a limit.

    - `type: "enabled"`

    - `token: optional string or null`

      The token in `stop_details.resumption` of the response that this request continues.

  - `BetaResumptionDisabled object`

    End the response at a limit.

    - `type: "disabled"`

- `speed: optional "standard" or "fast" or null`

  The inference speed mode for this request. `"fast"` enables high output-tokens-per-second inference.

  Some models require the `fast-mode-2026-02-01` beta header when `speed` is `"fast"`. See [fast mode](https://platform.claude.com/docs/en/build-with-claude/fast-mode?sdk=http) for which models.

  - `"standard"`

  - `"fast"`

- `system: optional string or array of BetaTextBlockParam`

  System prompt.

  A system prompt is a way of providing context and instructions to Claude, such as specifying a particular goal or role. See our [guide to system prompts](https://platform.claude.com/docs/en/build-with-claude/prompt-engineering/claude-prompting-best-practices?sdk=http#give-claude-a-role).

  - `string`

  - `array of BetaTextBlockParam`

    - `type: "text"`

    - `text: string`

      minLength: 1

    - `cache_control: optional BetaCacheControlEphemeral or null`

      Create a cache control breakpoint at this content block.

    - `citations: optional array of BetaTextCitationParam or null`

- `thinking: optional BetaThinkingConfigParam`

  Configuration for Claude's thinking.

  With `{"type": "adaptive"}`, Claude decides when and how much to think. With `{"type": "enabled"}` (manual extended thinking), you set a `budget_tokens` of at least 1,024. Thinking tokens count toward your `max_tokens` limit.

  Which `type` values are accepted, and what happens when you omit `thinking`, depend on the model. See [thinking](https://platform.claude.com/docs/en/build-with-claude/thinking?sdk=http#configuring-thinking) for each model's behavior.

  - `BetaThinkingConfigEnabled object`

    - `type: "enabled"`

    - `budget_tokens: number`

      Determines how many tokens Claude can use for its internal reasoning process. Larger budgets can enable more thorough analysis for complex problems, improving response quality.

      Must be ≥1024 and less than `max_tokens`.

      See [extended thinking](https://platform.claude.com/docs/en/build-with-claude/extended-thinking?sdk=http) for details.

      minimum: 1024

    - `block_binding: optional BetaThinkingBlockBinding or null`

      Controls for block binding: what happens when a thinking block this request sends back fails the conversation check. `null`, absent or an empty object means every default.

      - `prefix_mismatch_behavior: optional BetaThinkingPrefixMismatchBehavior or null`

        "error" (default) | "drop_block". What happens when a thinking block in `messages` fails the conversation check (it was created in a different conversation, or the messages before it have changed since). "error" fails the request with a 400 error. "drop_block" removes the failing blocks and the request proceeds; each removal is reported in `input_transformations`.

        - `"error"`

        - `"drop_block"`

    - `display: optional "summarized" or "omitted" or "updates" or "titles" or null`

      Controls how thinking content appears in the response. When set to `summarized`, thinking is returned normally. When set to `omitted`, thinking content is redacted but a signature is returned for multi-turn continuity. The default depends on the model; see [Controlling thinking display](https://platform.claude.com/docs/en/build-with-claude/thinking?sdk=http#controlling-thinking-display).

      - `"summarized"`

      - `"omitted"`

      - `"updates"`

      - `"titles"`

  - `BetaThinkingConfigDisabled object`

    - `type: "disabled"`

  - `BetaThinkingConfigBetweenTools object`

    - `type: "between_tools"`

  - `BetaThinkingConfigAdaptive object`

    - `type: "adaptive"`

    - `block_binding: optional BetaThinkingBlockBinding or null`

      Controls for block binding: what happens when a thinking block this request sends back fails the conversation check. `null`, absent or an empty object means every default.

    - `display: optional "summarized" or "omitted" or "updates" or "titles" or null`

      Controls how thinking content appears in the response. When set to `summarized`, thinking is returned normally. When set to `omitted`, thinking content is redacted but a signature is returned for multi-turn continuity. The default depends on the model; see [Controlling thinking display](https://platform.claude.com/docs/en/build-with-claude/thinking?sdk=http#controlling-thinking-display).

      - `"summarized"`

      - `"omitted"`

      - `"updates"`

      - `"titles"`

- `tool_choice: optional BetaToolChoice`

  How the model should use the provided tools. The model can use a specific tool, any available tool, decide by itself, or not use tools at all.

  - `BetaToolChoiceAuto object`

    The model will automatically decide whether to use tools.

    - `type: "auto"`

    - `disable_parallel_tool_use: optional boolean`

      Whether to disable parallel tool use.

      Defaults to `false`. If set to `true`, the model will output at most one tool use.

  - `BetaToolChoiceAny object`

    The model will use any available tools.

    - `type: "any"`

    - `disable_parallel_tool_use: optional boolean`

      Whether to disable parallel tool use.

      Defaults to `false`. If set to `true`, the model will output exactly one tool use.

  - `BetaToolChoiceTool object`

    The model will use the specified tool with `tool_choice.name`.

    - `type: "tool"`

    - `name: string`

      The name of the tool to use.

    - `disable_parallel_tool_use: optional boolean`

      Whether to disable parallel tool use.

      Defaults to `false`. If set to `true`, the model will output exactly one tool use.

  - `BetaToolChoiceNone object`

    The model will not be allowed to use tools.

    - `type: "none"`

- `tools: optional array of BetaTool or BetaToolBash20241022 or BetaToolBash20250124 or 26 more`

  Definitions of tools that the model may use.

  If you include `tools` in your API request, the model may return `tool_use` content blocks that represent the model's use of those tools. You can then run those tools using the tool input generated by the model and then optionally return results back to the model using `tool_result` content blocks.

  There are two types of tools: **client tools** and **server tools**. The behavior described below applies to client tools. For [server tools](https://platform.claude.com/docs/en/agents-and-tools/tool-use/server-tools?sdk=http), see their individual documentation as each has its own behavior (e.g., the [web search tool](https://platform.claude.com/docs/en/agents-and-tools/tool-use/web-search-tool?sdk=http)).

  Each tool definition includes:

  * `name`: Name of the tool.
  * `description`: Optional, but strongly-recommended description of the tool.
  * `input_schema`: [JSON schema](https://json-schema.org/draft/2020-12) for the tool `input` shape that the model will produce in `tool_use` output content blocks.

  For example, if you defined `tools` as:

  ```json
  [
    {
      "name": "get_stock_price",
      "description": "Get the current stock price for a given ticker symbol.",
      "input_schema": {
        "type": "object",
        "properties": {
          "ticker": {
            "type": "string",
            "description": "The stock ticker symbol, e.g. AAPL for Apple Inc."
          }
        },
        "required": ["ticker"]
      }
    }
  ]
  ```

  And then asked the model "What's the S&P 500 at today?", the model might produce `tool_use` content blocks in the response like this:

  ```json
  [
    {
      "type": "tool_use",
      "id": "toolu_01D7FLrfh4GYq7yT1ULFeyMV",
      "name": "get_stock_price",
      "input": { "ticker": "^GSPC" }
    }
  ]
  ```

  You might then run your `get_stock_price` tool with `{"ticker": "^GSPC"}` as an input, and return the following back to the model in a subsequent `user` message:

  ```json
  [
    {
      "type": "tool_result",
      "tool_use_id": "toolu_01D7FLrfh4GYq7yT1ULFeyMV",
      "content": "259.75 USD"
    }
  ]
  ```

  Tools can be used for workflows that include running client-side tools and functions, or more generally whenever you want the model to produce a particular JSON structure of output.

  See our [guide](https://platform.claude.com/docs/en/agents-and-tools/tool-use/overview?sdk=http) for more details.

  - `BetaTool object`

  - `BetaToolBash20241022 object`

  - `BetaToolBash20250124 object`

  - `BetaCodeExecutionTool20250522 object`

  - `BetaCodeExecutionTool20250825 object`

  - `BetaCodeExecutionTool20260120 object`

    A `tools` entry for the code execution tool, version `code_execution_20260120`. It adds REPL state persistence to version `code_execution_20250825`.

    REPL state persistence applies with programmatic tool calling. With it, the Python interpreter state, such as variable bindings, persists across requests that reuse the container.

    See the [code execution tool guide](https://platform.claude.com/docs/en/agents-and-tools/tool-use/code-execution-tool?sdk=http#tool-versions) to learn what each tool version adds.

  - `BetaCodeExecutionTool20260521 object`

    Code execution tool with REPL state persistence.

  - `BetaBrowserToolset20260801 object`

    The browser toolset: a single `tools[]` entry (carrying no
    `name`) that declares the browser tool family. The model is served
    the family's tool with any members disabled via `configs` removed
    from its schema.

  - `BetaToolComputerUse20241022 object`

  - `BetaMemoryTool20250818 object`

  - `BetaToolComputerUse20250124 object`

  - `BetaToolTextEditor20241022 object`

  - `BetaToolComputerUse20251124 object`

  - `BetaComputerToolset20260801 object`

    The computer toolset: a single `tools[]` entry (carrying no
    `name`) that declares the computer tool family. The model is
    served the family's tool with any members disabled via `configs`
    removed from its schema. Every member is enabled by default, zoom
    included. The single-tool options `display_number` and
    `enable_zoom` are not fields of a toolset entry — it carries only
    `type`, `configs`, and `cache_control`; zoom is controlled
    via `configs.zoom.enabled`.

  - `BetaToolTextEditor20250124 object`

  - `BetaToolTextEditor20250429 object`

  - `BetaToolTextEditor20250728 object`

  - `BetaWebSearchTool20250305 object`

  - `BetaWebFetchTool20250910 object`

  - `BetaWebSearchTool20260209 object`

  - `BetaWebFetchTool20260209 object`

  - `BetaWebFetchTool20260309 object`

    Web fetch tool with use_cache parameter for bypassing cached content.

  - `BetaWebSearchTool20260318 object`

  - `BetaWebFetchTool20260318 object`

  - `BetaAdvisorTool20260301 object`

  - `BetaToolSearchToolBM25_20251119 object`

  - `BetaToolSearchToolRegex20251119 object`

  - `BetaMCPToolset object`

    Configuration for a group of tools from an MCP server.

    Allows configuring enabled status and defer_loading for all tools
    from an MCP server, with optional per-tool overrides.

  - `BetaWaitTool20261101 object`

    The tool that the model calls when it has nothing to do until a running
    tool call has a result.

    Declare it from the first request of a conversation, so that `tools` does not
    change midway. A request must declare it once `messages` holds a `tool_result`
    whose `status` is `running`, or a later result for the same call.

    The API does not wait. After a `wait` call, send your next request when a
    result is ready, or when any `timeout_seconds` in the `wait` call's input or
    your `max_wait_seconds` has passed. In that request, answer the `wait` call
    with a `tool_result` of its own, and send each ready result as a `tool_result`
    with the `tool_use_id` of the call that it belongs to.

- `output_format: optional BetaJSONOutputFormat or null`

  **Deprecated**: Use `output_config.format` instead. This parameter will be removed in a future release.

  A schema to specify Claude's output format in responses. `output_config.format` replaces this parameter. See [structured outputs](https://platform.claude.com/docs/en/build-with-claude/structured-outputs?sdk=http)

## Returns

- `BetaMessageTokensCount object`

  - `context_management: BetaCountTokensContextManagementResponse or null`

    Information about context management applied to the message.

    - `original_input_tokens: number`

      The original token count before context management was applied

  - `input_tokens: number`

    The total number of tokens across the provided list of messages, system prompt, and tools.

## Errors

Any method can also return the general [HTTP errors](https://platform.claude.com/docs/en/api/errors?sdk=http).

Each code below is the value of `error.details.error_code` in the response body.

- `available_tools_limit_exceeded` (HTTP status 400)

  The tools available after a message exceed a limit on their number or their size.

- `claude_code_key_creator_not_member` (HTTP status 400)

  The API key belongs to the Claude Code workspace, and the user who created it is no longer a member of the organization or of that workspace.

- `compaction_block_ambiguous` (HTTP status 400)

  `messages` holds more than one `compaction` block with content. Send only the block the conversation returned last.

- `compaction_block_misplaced` (HTTP status 400)

  The `compaction` block is not the first block of the conversation, or is in a `system` message.

- `compaction_content_mismatch` (HTTP status 400)

  The `compaction` block's `content` differs from the text its `signature` recorded.

- `compaction_nothing_to_summarize` (HTTP status 400)

  `messages` holds no `user` or `assistant` content to summarize or adopt.

- `compaction_signature_invalid` (HTTP status 400)

  The `compaction` block's `signature` does not verify.

- `compaction_tool_changes_mismatch` (HTTP status 400)

  The `compaction` block's `tool_changes` differs from what was returned with the block.

- `document_text_limit_exceeded` (HTTP status 400)

  The request's PDFs hold too much text, or its cited documents and web search results could be split into too many sentences. Send less text.

- `mcp_server_name_invalid` (HTTP status 400)

  The model does not accept the name of an MCP server that the request names, in `mcp_servers` or in an `mcp_tool_use` block. Rename the server everywhere the request names it, then retry.

- `media_processing_failed` (HTTP status 400)

  The content of one or more images or documents in the request is corrupt, is not the kind of file that the block takes, or cannot be rendered. Replace or remove each block in `paths`, then retry. Token counting stops at the first PDF that fails, and then lists only that block.

- `organization_on_hold` (HTTP status 400)

  Anthropic has disabled the organization for trust and safety reasons. An organization disabled for any other reason, such as billing, does not get this code. `appeal_url`, when present, is where the organization can appeal.

- `organization_url_fetch_disabled` (HTTP status 400)

  Anthropic has turned off URL image and document sources, the `web_fetch` tool and `mcp_servers` for the organization, so the request cannot use them.

- `request_body_encoding_invalid` (HTTP status 400)

  The request body is not valid for its `Content-Encoding`.

- `request_body_encoding_unsupported` (HTTP status 400)

  The request's `Content-Encoding` is not supported.

- `request_json_values_limit_exceeded` (HTTP status 400)

  The request body holds more JSON values than the limit. Each string, number, boolean, null, array and object counts, at any depth; object keys do not. Send a request with fewer values.

- `resumption_request_changed` (HTTP status 400)

  The request differs from the paused request in a field that it must keep, or the blocks you appended are not the complete blocks returned before the pause. The message names the first field that differs. Send the same value, or the complete blocks.

- `resumption_token_invalid` (HTTP status 400)

  `resumption.token` is malformed or was not issued by Anthropic. Send the token from the paused response, unchanged.

- `resumption_token_required` (HTTP status 400)

  With `resumption` enabled, only a token can continue this response. Send the token from the paused response. If it has no token, start a new turn or disable `resumption`.

- `resumption_token_unusable` (HTTP status 400)

  The request could not continue from `resumption.token`. To start a new turn, remove the token and the blocks you appended, or on a Thread, create a new Thread.

- `tool_name_conflict` (HTTP status 400)

  A tool made available in `messages` takes a name that an available tool of another kind, or of another MCP server, already holds.

- `tool_reference_unresolved` (HTTP status 400)

  A tool change or MCP tool listing references a tool or MCP server that is not defined at that position in the conversation.

- `organization_mcp_servers_disabled` (HTTP status 403)

  An admin of the organization has turned off MCP servers in the Console, so the request cannot use `mcp_servers`.

- `organization_media_urls_disabled` (HTTP status 403)

  An admin of the organization has turned off URL sources in the Console, so the request cannot give an image or document by URL.

- `request_body_too_large_after_decoding` (HTTP status 413)

  The compressed request body exceeds the request size limit once decoded.

- `enforced_spend_limit_reached` (HTTP status 429)

  The organization has crossed the monthly API usage threshold of its API tier.

- `compaction_unavailable` (HTTP status 529)

  The compaction could not be completed for a transient server reason. Retry the request.

- `resumption_token_check_unavailable` (HTTP status 529)

  The server cannot check `resumption.token`, for a temporary reason. The token stays usable. Send the same request again.

## Example

```bash
curl https://api.anthropic.com/v1/messages/count_tokens \
    -H 'Content-Type: application/json' \
    -H 'anthropic-version: 2026-10-21' \
    -H "Authorization: Bearer $ANTHROPIC_API_KEY" \
    -d '{
          "messages": [
            {
              "content": "Hello, world",
              "role": "user"
            }
          ],
          "model": "claude-opus-5-5",
          "system": [
            {
              "text": "Today'\''s date is 2024-06-01.",
              "type": "text"
            }
          ],
          "thinking": {
            "type": "adaptive"
          },
          "tools": [
            {
              "input_schema": {
                "type": "object",
                "properties": {
                  "location": {
                    "description": "The city and state, e.g. San Francisco, CA",
                    "type": "string"
                  },
                  "unit": {
                    "description": "Unit for the output - one of (celsius, fahrenheit)",
                    "type": "string"
                  }
                },
                "required": [
                  "location"
                ]
              },
              "name": "name"
            }
          ]
        }'
```

### Response (200)

```json
{
  "context_management": {
    "original_input_tokens": 0
  },
  "input_tokens": 2095
}
```

## Example (Amazon Bedrock)

```bash
curl https://bedrock-mantle.$AWS_REGION.api.aws/anthropic/v1/messages/count_tokens \
    -H 'Content-Type: application/json' \
    -H 'anthropic-version: 2026-10-21' \
    --aws-sigv4 "aws:amz:$AWS_REGION:bedrock-mantle" \
    --user "$AWS_ACCESS_KEY_ID:$AWS_SECRET_ACCESS_KEY" \
    -H "x-amz-security-token: $AWS_SESSION_TOKEN" \
    -d '{
          "messages": [
            {
              "content": "Hello, world",
              "role": "user"
            }
          ],
          "model": "anthropic.claude-opus-5-5",
          "system": [
            {
              "text": "Today'\''s date is 2024-06-01.",
              "type": "text"
            }
          ],
          "thinking": {
            "type": "adaptive"
          },
          "tools": [
            {
              "input_schema": {
                "type": "object",
                "properties": {
                  "location": {
                    "description": "The city and state, e.g. San Francisco, CA",
                    "type": "string"
                  },
                  "unit": {
                    "description": "Unit for the output - one of (celsius, fahrenheit)",
                    "type": "string"
                  }
                },
                "required": [
                  "location"
                ]
              },
              "name": "name"
            }
          ]
        }'
```

## Example (Claude Platform on AWS)

```bash
curl https://aws-external-anthropic.$AWS_REGION.api.aws/v1/messages/count_tokens \
    -H 'Content-Type: application/json' \
    -H 'anthropic-version: 2026-10-21' \
    --aws-sigv4 "aws:amz:$AWS_REGION:aws-external-anthropic" \
    --user "$AWS_ACCESS_KEY_ID:$AWS_SECRET_ACCESS_KEY" \
    -H "x-amz-security-token: $AWS_SESSION_TOKEN" \
    -H "anthropic-workspace-id: $ANTHROPIC_AWS_WORKSPACE_ID" \
    -d '{
          "messages": [
            {
              "content": "Hello, world",
              "role": "user"
            }
          ],
          "model": "claude-opus-5-5",
          "system": [
            {
              "text": "Today'\''s date is 2024-06-01.",
              "type": "text"
            }
          ],
          "thinking": {
            "type": "adaptive"
          },
          "tools": [
            {
              "input_schema": {
                "type": "object",
                "properties": {
                  "location": {
                    "description": "The city and state, e.g. San Francisco, CA",
                    "type": "string"
                  },
                  "unit": {
                    "description": "Unit for the output - one of (celsius, fahrenheit)",
                    "type": "string"
                  }
                },
                "required": [
                  "location"
                ]
              },
              "name": "name"
            }
          ]
        }'
```

## Example (Google Cloud, Anthropic managed)

```bash
curl https://claude.googleapis.com/v1/projects/$ANTHROPIC_GOOGLE_CLOUD_PROJECT/locations/global/workspaces/$ANTHROPIC_GOOGLE_CLOUD_WORKSPACE_ID/invoke/v1/messages/count_tokens \
    -H 'Content-Type: application/json' \
    -H 'anthropic-version: 2026-10-21' \
    -H "Authorization: Bearer $(gcloud auth application-default print-access-token)" \
    -d '{
          "messages": [
            {
              "content": "Hello, world",
              "role": "user"
            }
          ],
          "model": "claude-opus-5-5",
          "system": [
            {
              "text": "Today'\''s date is 2024-06-01.",
              "type": "text"
            }
          ],
          "thinking": {
            "type": "adaptive"
          },
          "tools": [
            {
              "input_schema": {
                "type": "object",
                "properties": {
                  "location": {
                    "description": "The city and state, e.g. San Francisco, CA",
                    "type": "string"
                  },
                  "unit": {
                    "description": "Unit for the output - one of (celsius, fahrenheit)",
                    "type": "string"
                  }
                },
                "required": [
                  "location"
                ]
              },
              "name": "name"
            }
          ]
        }'
```

## Example (Microsoft Foundry)

```bash
curl https://$ANTHROPIC_FOUNDRY_RESOURCE.services.ai.azure.com/anthropic/v1/messages/count_tokens \
    -H 'Content-Type: application/json' \
    -H 'anthropic-version: 2026-10-21' \
    -H "api-key: $ANTHROPIC_FOUNDRY_API_KEY" \
    -d '{
          "messages": [
            {
              "content": "Hello, world",
              "role": "user"
            }
          ],
          "model": "claude-opus-5-5",
          "system": [
            {
              "text": "Today'\''s date is 2024-06-01.",
              "type": "text"
            }
          ],
          "thinking": {
            "type": "adaptive"
          },
          "tools": [
            {
              "input_schema": {
                "type": "object",
                "properties": {
                  "location": {
                    "description": "The city and state, e.g. San Francisco, CA",
                    "type": "string"
                  },
                  "unit": {
                    "description": "Unit for the output - one of (celsius, fahrenheit)",
                    "type": "string"
                  }
                },
                "required": [
                  "location"
                ]
              },
              "name": "name"
            }
          ]
        }'
```

## Example (Google Cloud, Google managed)

```bash
curl https://aiplatform.googleapis.com/v1/projects/$ANTHROPIC_VERTEX_PROJECT_ID/locations/global/publishers/anthropic/models/count-tokens:rawPredict \
    -H 'Content-Type: application/json' \
    -H "Authorization: Bearer $(gcloud auth application-default print-access-token)" \
    -d '{
          "anthropic_version": "2026-10-21",
          "model": "claude-opus-5-5",
          "messages": [
            {
              "content": "Hello, world",
              "role": "user"
            }
          ],
          "system": [
            {
              "text": "Today'\''s date is 2024-06-01.",
              "type": "text"
            }
          ],
          "thinking": {
            "type": "adaptive"
          },
          "tools": [
            {
              "input_schema": {
                "type": "object",
                "properties": {
                  "location": {
                    "description": "The city and state, e.g. San Francisco, CA",
                    "type": "string"
                  },
                  "unit": {
                    "description": "Unit for the output - one of (celsius, fahrenheit)",
                    "type": "string"
                  }
                },
                "required": [
                  "location"
                ]
              },
              "name": "name"
            }
          ]
        }'
```