---
title: Create a Credential
url: https://platform.claude.com/docs/en/api/beta/vaults/credentials/create
---

# Create a Credential

**POST** `/v1/vaults/{vault_id}/credentials`

Create a Credential

## Path parameters

- `vault_id: string`

  Identifier of the vault to create the credential in.

## Headers

- `"anthropic-version": optional string`

  The version of the Claude API you want to use.

  Read more about versioning and our version history [here](https://platform.claude.com/docs/en/api/versioning?sdk=http).

- `"anthropic-beta": optional array of AnthropicBeta`

  This endpoint is in beta: requests must send `managed-agents-2026-04-01` in this header.

  - `string`

  - `"computer-use-2024-10-22"`

  - `"computer-use-2025-01-24"`

  - `"output-128k-2025-02-19"`

  - `"mcp-client-2025-04-04"`

  - `"mcp-client-2025-11-20"`

  - `"dev-full-thinking-2025-05-14"`

  - `"interleaved-thinking-2025-05-14"`

  - `"code-execution-2025-05-22"`

  - `"context-1m-2025-08-07"`

  - `"context-management-2025-06-27"`

  - `"model-context-window-exceeded-2025-08-26"`

  - `"fast-mode-2026-02-01"`

  - `"output-300k-2026-03-24"`

  - `"user-profiles-2026-03-24"`

  - `"user-profiles-2026-08-18"`

  - `"user-profiles-2026-09-04"`

  - `"advisor-tool-2026-03-01"`

  - `"managed-agents-2026-04-01"`

  - `"dreaming-2026-04-21"`

  - `"thinking-token-count-2026-05-13"`

  - `"server-side-fallback-2026-06-01"`

  - `"server-side-fallback-2026-07-01"`

  - `"fallback-credit-2026-06-01"`

  - `"fallback-credit-2026-07-01"`

  - `"agent-memory-2026-07-22"`

  - `"mid-conversation-tool-changes-2026-07-01"`

  - `"compact-2026-01-12"`

  - `"computer-use-2025-11-24"`

  - `"mcp-tunnels-2026-06-22"`

  - `"structured-outputs-2025-11-13"`

  - `"task-budgets-2026-03-13"`

  - `"thinking-display-updates-2026-08-18"`

  - `"mid-conversation-output-config-2026-07-01"`

  - `"thinking-binding-controls-2026-08-01"`

  - `"mid-conversation-system-clear-at-2026-08-21"`

  - `"compact-2026-09-04"`

  - `"inline-tools-2026-09-15"`

  - `"mcp-client-2026-09-15"`

  - `"ce-plugins-2026-09-01"`

  - `"spend-limit-reads-2026-09-26"`

  - `"telemetry-destinations-2026-08-11"`

  - `"webhooks-2026-10-07"`

  - `"admin-user-sign-out-2026-10-08"`

  - `"message-threads-2026-08-12"`

  - `"analytics-usage-cost-2026-08-24"`

  - `"experimental-claude-tag-2026-10-21"`

  - `"admin-ip-allowlist-2026-10-22"`

  - `"ce-claude-code-managed-settings-2026-10-06"`

  - `"ce-connectors-2026-09-16"`

  - `"ce-project-tags-2026-10-09"`

  - `"efs-2026-10-01"`

  - `"google-managed-data-controls-2026-09-01"`

  - `"mcp-client-2026-11-21"`

  - `"platform-efs-attestation-2026-11-05"`

  - `"resumption-2026-10-08"`

  - `"thinking-display-titles-2026-12-01"`

  - `"user-profiles-billing-2026-10-01"`

- `"anthropic-workspace-id": optional string`

  Optional header to select the Workspace for this request. The value is a Workspace ID (for example, `wrkspc_011CZkZaBF1tNoB5wlCeusgy`).

  Only needed for credentials that can act on more than one Workspace. A credential that belongs to a specific Workspace may omit it; if sent, it must match that Workspace.

## Body parameters

- `auth: BetaManagedAgentsMCPOAuthCreateParams or BetaManagedAgentsStaticBearerCreateParams or BetaManagedAgentsEnvironmentVariableCreateParams`

  Authentication configuration for the credential.

  - `BetaManagedAgentsMCPOAuthCreateParams object`

    Parameters for creating an MCP OAuth credential.

    - `type: "mcp_oauth"`

    - `access_token: string`

      The OAuth access token to send to the MCP server.

      minLength: 1, maxLength: 8192, pattern: ^[^\x00-\x1f\x7f]*$

    - `mcp_server_url: string`

      URL of the MCP server this credential authenticates against.

      minLength: 1, maxLength: 2047

    - `expires_at: optional string or null`

      When `access_token` expires, in RFC 3339.

      Must be in the future.

      format: date-time

    - `refresh: optional BetaManagedAgentsMCPOAuthRefreshParams or null`

      Refresh token configuration, if the credential supports token refresh.

      - `client_id: string`

        The OAuth client ID to use when refreshing the access token. It can't be changed after the credential is created.

        minLength: 1, maxLength: 1024

      - `refresh_token: string`

        The OAuth refresh token that the API uses to get a new access token when the current one expires.

        minLength: 1, maxLength: 8192

      - `token_endpoint: string`

        Token endpoint URL used to refresh the access token.

        minLength: 1, maxLength: 2047

      - `token_endpoint_auth: BetaManagedAgentsTokenEndpointAuthNoneParam or BetaManagedAgentsTokenEndpointAuthBasicParam or BetaManagedAgentsTokenEndpointAuthPostParam`

        - `BetaManagedAgentsTokenEndpointAuthNoneParam object`

          Token endpoint requires no client authentication.

          - `type: "none"`

        - `BetaManagedAgentsTokenEndpointAuthBasicParam object`

          Token endpoint uses HTTP Basic authentication with client credentials.

          - `type: "client_secret_basic"`

          - `client_secret: string`

            The OAuth client secret, sent to `token_endpoint` with HTTP Basic authentication.

            minLength: 1, maxLength: 512

        - `BetaManagedAgentsTokenEndpointAuthPostParam object`

          Token endpoint uses POST body authentication with client credentials.

          - `type: "client_secret_post"`

          - `client_secret: string`

            The OAuth client secret, sent to `token_endpoint` in the POST body.

            minLength: 1, maxLength: 512

      - `resource: optional string or null`

        OAuth resource indicator.

        minLength: 1, maxLength: 2047

      - `scope: optional string or null`

        OAuth scope for the refresh request.

        minLength: 1, maxLength: 8192

  - `BetaManagedAgentsStaticBearerCreateParams object`

    Parameters for creating a static bearer token credential.

    - `type: "static_bearer"`

    - `token: string`

      The static bearer token to send to the MCP server, such as an API key or personal access token.

      minLength: 1, maxLength: 8192, pattern: ^[^\x00-\x1f\x7f]*$

    - `mcp_server_url: string`

      URL of the MCP server this credential authenticates against.

      minLength: 1, maxLength: 2047

  - `BetaManagedAgentsEnvironmentVariableCreateParams object`

    Parameters for creating an environment variable credential.

    - `type: "environment_variable"`

    - `networking: BetaManagedAgentsCredentialNetworkingParams`

      Outbound hosts the secret value is substituted on.

      - `BetaManagedAgentsUnrestrictedCredentialNetworkingParams object`

        Substitute the secret on any host the session's Environment network policy permits egress to. The Environment's network policy is the only boundary on where the secret can reach.

        - `type: "unrestricted"`

      - `BetaManagedAgentsLimitedCredentialNetworkingParams object`

        Substitute the secret only on requests to the listed hosts.

        - `type: "limited"`

        - `allowed_hosts: array of string`

          The destination hosts of the outbound requests that the credential's secret is substituted into.

          Each entry is a bare hostname (`api.example.com`), an IPv4 address (`192.0.2.1`), or a `*.` wildcard (`*.example.com`). URLs, ports, paths, and IPv6 addresses aren't accepted. The list can have up to 16 entries.

    - `secret_name: string`

      Name of the environment variable. Immutable after create.

      minLength: 1, maxLength: 255, pattern: ^[A-Z_][A-Z0-9_]*$

    - `secret_value: string`

      The secret to substitute into the agent's outbound requests. It's write-only and never returned in responses.

      minLength: 1, maxLength: 4096, pattern: ^[^\x00-\x1f\x7f]*$

    - `injection_location: optional BetaManagedAgentsInjectionLocationParams`

      Where in the outbound request the secret value may be substituted.

      - `body: optional boolean`

        Substitute when the placeholder appears in the request body.

      - `header: optional boolean`

        Substitute when the placeholder appears in a request header value.

- `display_name: optional string or null`

  Human-readable name for the credential. Up to 255 characters.

  maxLength: 255

- `metadata: optional map[string]`

  Arbitrary key-value metadata to attach to the credential. Maximum 16 pairs, keys up to 64 chars, values up to 512 chars.

## Returns

- `BetaManagedAgentsCredential object`

  A credential stored in a vault. Sensitive fields are never returned in responses.

  - `type: "vault_credential"`

  - `id: string`

    The unique ID of the credential (`vcrd_...`).

  - `archived_at: string or null`

    When the credential was archived. Null if not archived.

    format: date-time

  - `auth: BetaManagedAgentsMCPOAuthAuthResponse or BetaManagedAgentsStaticBearerAuthResponse or BetaManagedAgentsEnvironmentVariableAuthResponse`

    Authentication configuration for this credential.

    - `BetaManagedAgentsMCPOAuthAuthResponse object`

      OAuth credential details for an MCP server.

      - `type: "mcp_oauth"`

      - `mcp_server_url: string`

        URL of the MCP server this credential authenticates against.

      - `expires_at: optional string or null`

        When the credential's access token expires, in RFC 3339. Absent if the expiry isn't known.

        format: date-time

      - `refresh: optional BetaManagedAgentsMCPOAuthRefreshResponse or null`

        Refresh token configuration, if the credential supports token refresh.

        - `client_id: string`

          The OAuth client ID used when refreshing the access token.

        - `token_endpoint: string`

          Token endpoint URL used to refresh the access token.

        - `token_endpoint_auth: BetaManagedAgentsTokenEndpointAuthNoneResponse or BetaManagedAgentsTokenEndpointAuthBasicResponse or BetaManagedAgentsTokenEndpointAuthPostResponse`

          - `BetaManagedAgentsTokenEndpointAuthNoneResponse object`

            Token endpoint requires no client authentication.

            - `type: "none"`

          - `BetaManagedAgentsTokenEndpointAuthBasicResponse object`

            Token endpoint uses HTTP Basic authentication with client credentials.

            - `type: "client_secret_basic"`

          - `BetaManagedAgentsTokenEndpointAuthPostResponse object`

            Token endpoint uses POST body authentication with client credentials.

            - `type: "client_secret_post"`

        - `resource: optional string or null`

          OAuth resource indicator.

        - `scope: optional string or null`

          OAuth scope for the refresh request.

    - `BetaManagedAgentsStaticBearerAuthResponse object`

      Static bearer token credential details for an MCP server.

      - `type: "static_bearer"`

      - `mcp_server_url: string`

        URL of the MCP server this credential authenticates against.

    - `BetaManagedAgentsEnvironmentVariableAuthResponse object`

      Environment variable credential details. The secret value is never returned.

      - `type: "environment_variable"`

      - `injection_location: BetaManagedAgentsInjectionLocationResponse`

        Where in the outbound request the secret value is substituted.

        - `body: boolean`

          Whether the placeholder is substituted in the request body.

        - `header: boolean`

          Whether the placeholder is substituted in request header values.

      - `networking: BetaManagedAgentsUnrestrictedCredentialNetworkingResponse or BetaManagedAgentsLimitedCredentialNetworkingResponse`

        Outbound hosts the secret value is substituted on.

        - `BetaManagedAgentsUnrestrictedCredentialNetworkingResponse object`

          The secret is substituted on any host the session's Environment network policy permits egress to.

          - `type: "unrestricted"`

        - `BetaManagedAgentsLimitedCredentialNetworkingResponse object`

          The secret is substituted only on requests to the listed hosts.

          - `type: "limited"`

          - `allowed_hosts: array of string`

            The destination hosts of the outbound requests that the credential's secret is substituted into.

            An entry matches the request host exactly. An entry such as `*.example.com` matches any subdomain of `example.com` but not `example.com` itself.

      - `secret_name: string`

        Name of the environment variable.

  - `created_at: string`

    A timestamp in RFC 3339 format

    format: date-time

  - `metadata: map[string]`

    Arbitrary key-value metadata attached to the credential.

  - `updated_at: string`

    A timestamp in RFC 3339 format

    format: date-time

  - `vault_id: string`

    Identifier of the vault this credential belongs to.

  - `display_name: optional string or null`

    Human-readable name for the credential.

## Example

```bash
curl https://api.anthropic.com/v1/vaults/$VAULT_ID/credentials \
    -H 'Content-Type: application/json' \
    -H 'anthropic-version: 2026-10-21' \
    -H 'anthropic-beta: managed-agents-2026-04-01' \
    -H "Authorization: Bearer $ANTHROPIC_API_KEY" \
    -d '{
          "auth": {
            "token": "bearer_exampletoken",
            "mcp_server_url": "https://example-server.modelcontextprotocol.io/sse",
            "type": "static_bearer"
          },
          "display_name": "Example credential",
          "metadata": {
            "environment": "production"
          }
        }'
```

### Response (200)

```json
{
  "id": "vcrd_011CZkZEMt8gZan2iYPQfSkw",
  "archived_at": null,
  "auth": {
    "mcp_server_url": "https://example-server.modelcontextprotocol.io/sse",
    "type": "static_bearer"
  },
  "created_at": "2026-03-15T10:00:00Z",
  "metadata": {
    "environment": "production"
  },
  "type": "vault_credential",
  "updated_at": "2026-03-15T10:00:00Z",
  "vault_id": "vlt_011CZkZDLs7fYzm1hXNPeRjv",
  "display_name": "Example credential"
}
```

## Example (Claude Platform on AWS)

```bash
curl https://aws-external-anthropic.$AWS_REGION.api.aws/v1/vaults/$VAULT_ID/credentials \
    -H 'Content-Type: application/json' \
    -H 'anthropic-version: 2026-10-21' \
    -H 'anthropic-beta: managed-agents-2026-04-01' \
    --aws-sigv4 "aws:amz:$AWS_REGION:aws-external-anthropic" \
    --user "$AWS_ACCESS_KEY_ID:$AWS_SECRET_ACCESS_KEY" \
    -H "x-amz-security-token: $AWS_SESSION_TOKEN" \
    -H "anthropic-workspace-id: $ANTHROPIC_AWS_WORKSPACE_ID" \
    -d '{
          "auth": {
            "token": "bearer_exampletoken",
            "mcp_server_url": "https://example-server.modelcontextprotocol.io/sse",
            "type": "static_bearer"
          },
          "display_name": "Example credential",
          "metadata": {
            "environment": "production"
          }
        }'
```

## Example (Google Cloud, Anthropic managed)

```bash
curl https://claude.googleapis.com/v1/projects/$ANTHROPIC_GOOGLE_CLOUD_PROJECT/locations/global/workspaces/$ANTHROPIC_GOOGLE_CLOUD_WORKSPACE_ID/invoke/v1/vaults/$VAULT_ID/credentials \
    -H 'Content-Type: application/json' \
    -H 'anthropic-version: 2026-10-21' \
    -H 'anthropic-beta: managed-agents-2026-04-01' \
    -H "Authorization: Bearer $(gcloud auth application-default print-access-token)" \
    -d '{
          "auth": {
            "token": "bearer_exampletoken",
            "mcp_server_url": "https://example-server.modelcontextprotocol.io/sse",
            "type": "static_bearer"
          },
          "display_name": "Example credential",
          "metadata": {
            "environment": "production"
          }
        }'
```