---
title: Create a Dream
url: https://platform.claude.com/docs/en/api/beta/dreams/create
---

# Create a Dream

**POST** `/v1/dreams`

Start an asynchronous job that uses past sessions to produce a reorganized version of a memory store and get back the dream to poll for the result.

By default the dream writes its result to a new memory store and doesn't change the input memory store. The response has `status` set to `pending` and an empty `outputs` array. Poll the dream until `status` is `completed`, `failed`, or `canceled`.

See the [Dreams guide](https://platform.claude.com/docs/en/managed-agents/dreams?sdk=http#create-a-dream) to learn more about creating dreams.

## Headers

- `"anthropic-version": optional string`

  The version of the Claude API you want to use.

  Read more about versioning and our version history [here](https://platform.claude.com/docs/en/api/versioning?sdk=http).

- `"anthropic-beta": optional array of AnthropicBeta`

  This endpoint is in beta: requests must send `dreaming-2026-04-21` in this header.

  - `string`

  - `"computer-use-2024-10-22"`

  - `"computer-use-2025-01-24"`

  - `"output-128k-2025-02-19"`

  - `"mcp-client-2025-04-04"`

  - `"mcp-client-2025-11-20"`

  - `"dev-full-thinking-2025-05-14"`

  - `"interleaved-thinking-2025-05-14"`

  - `"code-execution-2025-05-22"`

  - `"context-1m-2025-08-07"`

  - `"context-management-2025-06-27"`

  - `"model-context-window-exceeded-2025-08-26"`

  - `"fast-mode-2026-02-01"`

  - `"output-300k-2026-03-24"`

  - `"user-profiles-2026-03-24"`

  - `"user-profiles-2026-08-18"`

  - `"user-profiles-2026-09-04"`

  - `"advisor-tool-2026-03-01"`

  - `"managed-agents-2026-04-01"`

  - `"dreaming-2026-04-21"`

  - `"thinking-token-count-2026-05-13"`

  - `"server-side-fallback-2026-06-01"`

  - `"server-side-fallback-2026-07-01"`

  - `"fallback-credit-2026-06-01"`

  - `"fallback-credit-2026-07-01"`

  - `"agent-memory-2026-07-22"`

  - `"mid-conversation-tool-changes-2026-07-01"`

  - `"compact-2026-01-12"`

  - `"computer-use-2025-11-24"`

  - `"mcp-tunnels-2026-06-22"`

  - `"structured-outputs-2025-11-13"`

  - `"task-budgets-2026-03-13"`

  - `"thinking-display-updates-2026-08-18"`

  - `"mid-conversation-output-config-2026-07-01"`

  - `"thinking-binding-controls-2026-08-01"`

  - `"mid-conversation-system-clear-at-2026-08-21"`

  - `"compact-2026-09-04"`

  - `"inline-tools-2026-09-15"`

  - `"mcp-client-2026-09-15"`

  - `"ce-plugins-2026-09-01"`

  - `"spend-limit-reads-2026-09-26"`

  - `"telemetry-destinations-2026-08-11"`

  - `"webhooks-2026-10-07"`

  - `"admin-user-sign-out-2026-10-08"`

  - `"message-threads-2026-08-12"`

  - `"analytics-usage-cost-2026-08-24"`

  - `"experimental-claude-tag-2026-10-21"`

  - `"admin-ip-allowlist-2026-10-22"`

  - `"ce-claude-code-managed-settings-2026-10-06"`

  - `"ce-connectors-2026-09-16"`

  - `"ce-project-tags-2026-10-09"`

  - `"efs-2026-10-01"`

  - `"google-managed-data-controls-2026-09-01"`

  - `"mcp-client-2026-11-21"`

  - `"platform-efs-attestation-2026-11-05"`

  - `"resumption-2026-10-08"`

  - `"thinking-display-titles-2026-12-01"`

  - `"user-profiles-billing-2026-10-01"`

- `"anthropic-workspace-id": optional string`

  Optional header to select the Workspace for this request. The value is a Workspace ID (for example, `wrkspc_011CZkZaBF1tNoB5wlCeusgy`).

  Only needed for credentials that can act on more than one Workspace. A credential that belongs to a specific Workspace may omit it; if sent, it must match that Workspace.

## Body parameters

- `inputs: array of BetaDreamInput`

  The memory store and sessions for the dream to read, as exactly one `memory_store` entry and exactly one `sessions` entry.

  - `BetaDreamMemoryStoreInput object`

    The memory store that a dream reads, given as an entry in `inputs`.

    With `output_behavior` set to `update_existing`, the dream writes its result into this memory store. Otherwise the dream doesn't change it.

    - `type: "memory_store"`

    - `memory_store_id: string`

      The ID of the memory store for the dream to read (`memstore_...`).

      The memory store must be in the same workspace as the dream and must not be archived.

      minLength: 1

  - `BetaDreamSessionsInput object`

    The sessions that a dream reads, given as an entry in `inputs`.

    - `type: "sessions"`

    - `session_ids: array of string`

      The IDs of the sessions whose transcripts the dream reads (`sesn_...`).

      Give 1 to 100 IDs, with no duplicates. Each session must be in the same workspace as the dream. Responses list the IDs in sorted order.

- `model: string or BetaDreamModelConfigParam`

  The model that runs a dream, given as a model ID or as an object with `id` and `speed`.

  In the object form, `speed` can only be `standard`.

  The [Availability section of the Dreams guide](https://platform.claude.com/docs/en/managed-agents/dreams?sdk=http#feature-availability) lists the supported models.

  - `string`

  - `BetaDreamModelConfigParam object`

    The object form of `model` in a request to create a dream.

    - `id: string`

      The ID of the model to run the dream with.

      The ID can be 1 to 256 characters long.

      The [Availability section of the Dreams guide](https://platform.claude.com/docs/en/managed-agents/dreams?sdk=http#feature-availability) lists the supported models.

      minLength: 1, maxLength: 256

    - `speed: optional "standard" or "fast" or null`

      How fast the model generates output for the dream. Defaults to `standard`.

      Dreams accept only `standard`.

      - `"standard"`

      - `"fast"`

- `instructions: optional string or null`

  Guidance that steers how the dream reads the sessions and organizes the output memory store, from 1 to 4,096 characters.

  See the [Dreams guide](https://platform.claude.com/docs/en/managed-agents/dreams?sdk=http#steer-with-instructions) for what kinds of instructions work well.

  minLength: 1, maxLength: 4096

- `output_behavior: optional BetaOutputBehavior`

  Which memory store a dream writes its result to. Defaults to `create_new` when left out of a create request.

  - `BetaOutputBehaviorCreateNew object`

    Write the result to a new memory store that starts as a copy of the input memory store. This is the default.

    The new memory store is in the same workspace as the dream. The dream doesn't change the input memory store.

    - `type: "create_new"`

  - `BetaOutputBehaviorUpdateExisting object`

    Write the result into the input memory store instead of a new memory store.

    The credential must be allowed to write memory stores, or the request returns a 403 error. While another `update_existing` dream on the same memory store hasn't fully stopped, the request returns a 409 error.

    - `type: "update_existing"`

    - `memory_store_id: string`

      The ID of the memory store for the dream to write its result to (`memstore_...`). It must be the memory store in the `memory_store` entry of `inputs`.

      minLength: 1

## Returns

- `BetaDream object`

  An asynchronous job that reads a memory store and past sessions, then writes a reorganized version of that memory store.

  By default the dream writes its result to a new memory store and doesn't change the input memory store. With `output_behavior` set to `update_existing`, it writes its result into the input memory store instead.

  The Dreams API is in research preview: the request and response shapes are volatile and may change without the deprecation period that applies to stable endpoints.

  See the [Dreams guide](https://platform.claude.com/docs/en/managed-agents/dreams?sdk=http#how-it-works) for what a dream reads and produces.

  - `type: "dream"`

  - `id: string`

    The unique ID of the dream (`drm_...`).

  - `archived_at: string or null`

    When the dream was archived, in RFC 3339, or `null` if it hasn't been archived.

    format: date-time

  - `created_at: string`

    When the dream was created, in RFC 3339.

    Lists of dreams are sorted by this time, newest first.

    format: date-time

  - `ended_at: string or null`

    When the dream reached `completed`, `failed`, or `canceled`, in RFC 3339, or `null` if it is still `pending` or `running`.

    format: date-time

  - `error: BetaDreamErrorObject or null`

    Why the dream failed, or `null` if `status` isn't `failed`.

    - `type: string`

      A code for why the dream failed, such as `timeout` or `internal_error`.

      The [Dreams guide](https://platform.claude.com/docs/en/managed-agents/dreams?sdk=http#errors) lists common error codes and when they occur.

    - `message: string`

      A human-readable explanation of why the dream failed.

  - `inputs: array of BetaDreamInput`

    The sources that the dream reads, from the request that created it.

    - `BetaDreamMemoryStoreInput object`

      The memory store that a dream reads, given as an entry in `inputs`.

      With `output_behavior` set to `update_existing`, the dream writes its result into this memory store. Otherwise the dream doesn't change it.

      - `type: "memory_store"`

      - `memory_store_id: string`

        The ID of the memory store for the dream to read (`memstore_...`).

        The memory store must be in the same workspace as the dream and must not be archived.

        minLength: 1

    - `BetaDreamSessionsInput object`

      The sessions that a dream reads, given as an entry in `inputs`.

      - `type: "sessions"`

      - `session_ids: array of string`

        The IDs of the sessions whose transcripts the dream reads (`sesn_...`).

        Give 1 to 100 IDs, with no duplicates. Each session must be in the same workspace as the dream. Responses list the IDs in sorted order.

  - `instructions: string or null`

    The guidance given when the dream was created, or `null` if none was given.

  - `model: BetaDreamModelConfig`

    The model that runs a dream, from the request that created it.

    The dream uses this model for all of its work. The response always gives the model as an object, even if the request gave only a model ID.

    - `id: string`

      The ID of the model that runs the dream, as given in the request that created it.

      minLength: 1, maxLength: 256

    - `speed: optional "standard" or "fast"`

      How fast the model generates output for the dream. Always `standard`.

      - `"standard"`

      - `"fast"`

  - `output_behavior: BetaOutputBehavior`

    Where the dream writes its result, as set in the request that created the dream. If that request left out `output_behavior`, the dream used the `create_new` behavior.

    - `BetaOutputBehaviorCreateNew object`

      Write the result to a new memory store that starts as a copy of the input memory store. This is the default.

      The new memory store is in the same workspace as the dream. The dream doesn't change the input memory store.

      - `type: "create_new"`

    - `BetaOutputBehaviorUpdateExisting object`

      Write the result into the input memory store instead of a new memory store.

      The credential must be allowed to write memory stores, or the request returns a 403 error. While another `update_existing` dream on the same memory store hasn't fully stopped, the request returns a 409 error.

      - `type: "update_existing"`

      - `memory_store_id: string`

        The ID of the memory store for the dream to write its result to (`memstore_...`). It must be the memory store in the `memory_store` entry of `inputs`.

        minLength: 1

  - `outputs: array of BetaDreamOutput`

    The memory store that holds the dream's result, as a one-item array, or an empty array until the dream records that memory store.

    The array is empty while the dream is `pending` and for a short time after it starts `running`. It can stay empty if the dream fails or is canceled before then. The memory store holds the complete result only once `status` is `completed`.

    See the [Dreams guide](https://platform.claude.com/docs/en/managed-agents/dreams?sdk=http#use-the-output) for how to review and use the result.

    - `type: "memory_store"`

    - `memory_store_id: string`

      The ID of the memory store that the dream writes its result to (`memstore_...`).

      With `output_behavior` set to `create_new`, this is a new memory store. With `update_existing`, it is the input memory store.

  - `session_id: string or null`

    The ID of the session that runs the dream (`sesn_...`), or `null` if that session hasn't started.

    Stream that session's events to follow what the dream reads and writes.

    See the [Dreams guide](https://platform.claude.com/docs/en/managed-agents/dreams?sdk=http#watch-the-pipeline-run) for how to watch a running dream.

  - `status: BetaDreamStatus`

    Where a dream is in its lifecycle.

    `completed`, `failed`, and `canceled` are final: once a dream has one of these statuses, its status doesn't change again.

    See the [Dreams guide](https://platform.claude.com/docs/en/managed-agents/dreams?sdk=http#lifecycle) for what each status means.

    - `"pending"`

      The dream is waiting to start and hasn't read its inputs yet.

      `outputs` is empty and every `usage` count is zero.

    - `"running"`

      The dream is reading its inputs and writing its result.

      `usage` updates while the dream has this status.

    - `"completed"`

      The dream finished and its output memory store holds the complete result.

    - `"failed"`

      The dream stopped with an error, which `error` describes.

      If `outputs` references a memory store, that memory store keeps what the dream wrote before it stopped.

    - `"canceled"`

      A cancel request stopped the dream before it reached `completed` or `failed`.

      If `outputs` references a memory store, that memory store keeps what the dream wrote. `usage` can keep changing after the cancel.

  - `usage: BetaDreamUsage`

    The dream's token counts, which stop changing once its `status` is `completed` or `failed`. After a cancel, they can keep changing.

    - `cache_creation_input_tokens: number`

      The dream's input tokens that were written to the prompt cache, for both the 5-minute and 1-hour cache durations.

      format: int32

    - `cache_read_input_tokens: number`

      The dream's input tokens that were read from the prompt cache.

      format: int32

    - `input_tokens: number`

      The dream's input tokens that weren't read from or written to the prompt cache.

      format: int32

    - `output_tokens: number`

      The tokens that the model generated for the dream.

      format: int32

## Example

```bash
curl https://api.anthropic.com/v1/dreams \
    -H 'Content-Type: application/json' \
    -H 'anthropic-version: 2026-10-21' \
    -H 'anthropic-beta: dreaming-2026-04-21' \
    -H "Authorization: Bearer $ANTHROPIC_API_KEY" \
    -d '{
          "inputs": [
            {
              "memory_store_id": "x",
              "type": "memory_store"
            }
          ],
          "model": "string"
        }'
```

### Response (200)

```json
{
  "id": "id",
  "archived_at": "2019-12-27T18:11:19.117Z",
  "created_at": "2019-12-27T18:11:19.117Z",
  "ended_at": "2019-12-27T18:11:19.117Z",
  "error": {
    "message": "message",
    "type": "type"
  },
  "inputs": [
    {
      "memory_store_id": "x",
      "type": "memory_store"
    }
  ],
  "instructions": "instructions",
  "model": {
    "id": "x",
    "speed": "standard"
  },
  "output_behavior": {
    "type": "create_new"
  },
  "outputs": [
    {
      "memory_store_id": "memory_store_id",
      "type": "memory_store"
    }
  ],
  "session_id": "session_id",
  "status": "pending",
  "type": "dream",
  "usage": {
    "cache_creation_input_tokens": 0,
    "cache_read_input_tokens": 0,
    "input_tokens": 0,
    "output_tokens": 0
  }
}
```

## Example (Claude Platform on AWS)

```bash
curl https://aws-external-anthropic.$AWS_REGION.api.aws/v1/dreams \
    -H 'Content-Type: application/json' \
    -H 'anthropic-version: 2026-10-21' \
    -H 'anthropic-beta: dreaming-2026-04-21' \
    --aws-sigv4 "aws:amz:$AWS_REGION:aws-external-anthropic" \
    --user "$AWS_ACCESS_KEY_ID:$AWS_SECRET_ACCESS_KEY" \
    -H "x-amz-security-token: $AWS_SESSION_TOKEN" \
    -H "anthropic-workspace-id: $ANTHROPIC_AWS_WORKSPACE_ID" \
    -d '{
          "inputs": [
            {
              "memory_store_id": "x",
              "type": "memory_store"
            }
          ],
          "model": "string"
        }'
```

## Example (Google Cloud, Anthropic managed)

```bash
curl https://claude.googleapis.com/v1/projects/$ANTHROPIC_GOOGLE_CLOUD_PROJECT/locations/global/workspaces/$ANTHROPIC_GOOGLE_CLOUD_WORKSPACE_ID/invoke/v1/dreams \
    -H 'Content-Type: application/json' \
    -H 'anthropic-version: 2026-10-21' \
    -H 'anthropic-beta: dreaming-2026-04-21' \
    -H "Authorization: Bearer $(gcloud auth application-default print-access-token)" \
    -d '{
          "inputs": [
            {
              "memory_store_id": "x",
              "type": "memory_store"
            }
          ],
          "model": "string"
        }'
```