---
title: Create a Memory (Amazon Bedrock)
url: https://platform.claude.com/docs/en/api/beta/bedrock/memory_stores/memories/create
---

# Create a Memory (Amazon Bedrock)

**POST** `/anthropic/v1/memory_stores/{memory_store_id}/memories`

Create a Memory

## Path parameters

- `memory_store_id: string`

  The ID of the memory store to create the memory in (`memstore_...`).

## Query parameters

- `view: optional BetaManagedAgentsMemoryView`

  Whether a `memory` or `memory_version` in the response includes its `content`. Defaults to `full` on retrieve operations and to `basic` on list, create, and update operations.

  With `full`, list operations return at most 20 items per page.

  - `"basic"`

    Return the object with `content` set to `null`. The `content_size_bytes` and `content_sha256` fields remain populated, so sync clients can diff without fetching content.

  - `"full"`

    Return the object with `content` populated. On list endpoints, `view=full` caps `limit` at 20.

## Headers

- `"anthropic-version": optional string`

  The version of the Claude API you want to use.

  Read more about versioning and our version history [here](https://platform.claude.com/docs/en/api/versioning?sdk=http).

- `"anthropic-beta": optional array of AnthropicBeta`

  This endpoint is in beta: requests must send `managed-agents-2026-04-01` in this header.

  - `string`

  - `"computer-use-2024-10-22"`

  - `"computer-use-2025-01-24"`

  - `"output-128k-2025-02-19"`

  - `"mcp-client-2025-04-04"`

  - `"mcp-client-2025-11-20"`

  - `"dev-full-thinking-2025-05-14"`

  - `"interleaved-thinking-2025-05-14"`

  - `"code-execution-2025-05-22"`

  - `"context-1m-2025-08-07"`

  - `"context-management-2025-06-27"`

  - `"model-context-window-exceeded-2025-08-26"`

  - `"fast-mode-2026-02-01"`

  - `"output-300k-2026-03-24"`

  - `"user-profiles-2026-03-24"`

  - `"user-profiles-2026-08-18"`

  - `"user-profiles-2026-09-04"`

  - `"advisor-tool-2026-03-01"`

  - `"managed-agents-2026-04-01"`

  - `"dreaming-2026-04-21"`

  - `"thinking-token-count-2026-05-13"`

  - `"server-side-fallback-2026-06-01"`

  - `"server-side-fallback-2026-07-01"`

  - `"fallback-credit-2026-06-01"`

  - `"fallback-credit-2026-07-01"`

  - `"agent-memory-2026-07-22"`

  - `"mid-conversation-tool-changes-2026-07-01"`

  - `"compact-2026-01-12"`

  - `"computer-use-2025-11-24"`

  - `"mcp-tunnels-2026-06-22"`

  - `"structured-outputs-2025-11-13"`

  - `"task-budgets-2026-03-13"`

  - `"thinking-display-updates-2026-08-18"`

  - `"mid-conversation-output-config-2026-07-01"`

  - `"thinking-binding-controls-2026-08-01"`

  - `"mid-conversation-system-clear-at-2026-08-21"`

  - `"compact-2026-09-04"`

  - `"inline-tools-2026-09-15"`

  - `"mcp-client-2026-09-15"`

  - `"ce-plugins-2026-09-01"`

  - `"spend-limit-reads-2026-09-26"`

  - `"telemetry-destinations-2026-08-11"`

  - `"webhooks-2026-10-07"`

  - `"admin-user-sign-out-2026-10-08"`

  - `"message-threads-2026-08-12"`

  - `"analytics-usage-cost-2026-08-24"`

  - `"experimental-claude-tag-2026-10-21"`

  - `"admin-ip-allowlist-2026-10-22"`

  - `"ce-claude-code-managed-settings-2026-10-06"`

  - `"ce-connectors-2026-09-16"`

  - `"ce-project-tags-2026-10-09"`

  - `"efs-2026-10-01"`

  - `"google-managed-data-controls-2026-09-01"`

  - `"mcp-client-2026-11-21"`

  - `"platform-efs-attestation-2026-11-05"`

  - `"resumption-2026-10-08"`

  - `"thinking-display-titles-2026-12-01"`

  - `"user-profiles-billing-2026-10-01"`

## Body parameters

- `content: string or null`

  The UTF-8 text content of the new memory. Pass `""` to create an empty memory.

  The maximum size is 100 kB (102,400 bytes).

- `path: string`

  The path of the new memory, such as `/projects/foo/notes.md`. Paths are case-sensitive.

  A path starts with `/` and has 1 to 20 segments. A segment can't be empty and can't be `.` or `..`. A path can't contain control characters, format characters, or the line and paragraph separators U+2028 and U+2029. It must be in Unicode Normalization Form C and at most 1,024 bytes long.

  minLength: 2, maxLength: 1024, pattern: ^(/[^/ ]+)+$

## Returns

- `BetaManagedAgentsMemory object`

  A text document at a path inside a memory store.

  `content` is `null` when the response uses `view=basic`. `content_size_bytes` and `content_sha256` are always set, so you can detect changes without fetching the content. To retrieve, update, or delete a memory, pass its ID, which stays the same when its path changes.

  See the [memory guide](https://platform.claude.com/docs/en/managed-agents/memory?sdk=http#view-and-edit-memories) to learn more about working with memories.

  - `type: "memory"`

  - `id: string`

    The unique ID of the memory (`mem_...`). It stays the same when the memory's path changes.

    To retrieve, update, or delete the memory, pass this ID.

  - `content_sha256: string`

    Lowercase hex SHA-256 digest of the UTF-8 `content` bytes (64 characters). The server applies no normalization, so clients can compute the same hash locally for staleness checks and as the value for a `content_sha256` precondition on update. Always populated, regardless of `view`.

  - `content_size_bytes: number`

    The size of the memory's `content` in UTF-8 bytes. It is set regardless of `view`.

    format: int32

  - `created_at: string`

    When this memory was created, in RFC 3339 format.

    format: date-time

  - `memory_store_id: string`

    ID of the memory store this memory belongs to (a `memstore_...` value).

  - `memory_version_id: string`

    The ID of the memory version that holds the memory's current content (`memver_...`).

    Memory versions don't have a flag that marks the latest one. Compare their IDs with this field instead.

    See the [memory guide](https://platform.claude.com/docs/en/managed-agents/memory?sdk=http#audit-memory-changes) to learn more about memory versions.

  - `path: string`

    Hierarchical path of the memory within the store, e.g. `/projects/foo/notes.md`. Always starts with `/`. Paths are case-sensitive and unique within a store. Maximum 1,024 bytes.

  - `updated_at: string`

    When the memory was last changed, in RFC 3339.

    To find out who made the change, look at `created_by` on the memory version that `memory_version_id` references.

    format: date-time

  - `content: optional string or null`

    The memory's UTF-8 text content, or `null` when the response uses `view=basic`.

    The maximum size is 100 kB (102,400 bytes).

## Example

```bash
curl https://bedrock.$AWS_REGION.amazonaws.com/anthropic/v1/memory_stores/$MEMORY_STORE_ID/memories \
    -H 'Content-Type: application/json' \
    -H 'anthropic-version: 2026-10-21' \
    -H 'anthropic-beta: managed-agents-2026-04-01' \
    --aws-sigv4 "aws:amz:$AWS_REGION:bedrock" \
    --user "$AWS_ACCESS_KEY_ID:$AWS_SECRET_ACCESS_KEY" \
    -H "x-amz-security-token: $AWS_SESSION_TOKEN" \
    -d '{
          "content": "content",
          "path": "/P"
        }'
```

### Response (200)

```json
{
  "id": "id",
  "content_sha256": "content_sha256",
  "content_size_bytes": 0,
  "created_at": "2019-12-27T18:11:19.117Z",
  "memory_store_id": "memory_store_id",
  "memory_version_id": "memory_version_id",
  "path": "path",
  "type": "memory",
  "updated_at": "2019-12-27T18:11:19.117Z",
  "content": "content"
}
```