---
title: Create a Memory
url: https://platform.claude.com/docs/en/api/beta/memory_stores/memories/create
---

# Create a Memory

See the [Amazon Bedrock version](/docs/en/api/http/beta/bedrock/memory_stores/memories/create.md) of this page.

**POST** `/v1/memory_stores/{memory_store_id}/memories`

Create a Memory

## Path parameters

- `memory_store_id: string`

  The ID of the memory store to create the memory in (`memstore_...`).

## Query parameters

- `view: optional BetaManagedAgentsMemoryView`

  Whether a `memory` or `memory_version` in the response includes its `content`. Defaults to `full` on retrieve operations and to `basic` on list, create, and update operations.

  With `full`, list operations return at most 20 items per page.

  - `"basic"`

    Return the object with `content` set to `null`. The `content_size_bytes` and `content_sha256` fields remain populated, so sync clients can diff without fetching content.

  - `"full"`

    Return the object with `content` populated. On list endpoints, `view=full` caps `limit` at 20.

## Headers

- `"anthropic-version": optional string`

  The version of the Claude API you want to use.

  Read more about versioning and our version history [here](https://platform.claude.com/docs/en/api/versioning?sdk=http).

- `"anthropic-beta": optional array of AnthropicBeta`

  This endpoint is in beta: requests must send `agent-memory-2026-07-22` or `managed-agents-2026-04-01` in this header.

  - `string`

  - `"computer-use-2024-10-22"`

  - `"computer-use-2025-01-24"`

  - `"output-128k-2025-02-19"`

  - `"mcp-client-2025-04-04"`

  - `"mcp-client-2025-11-20"`

  - `"dev-full-thinking-2025-05-14"`

  - `"interleaved-thinking-2025-05-14"`

  - `"code-execution-2025-05-22"`

  - `"context-1m-2025-08-07"`

  - `"context-management-2025-06-27"`

  - `"model-context-window-exceeded-2025-08-26"`

  - `"fast-mode-2026-02-01"`

  - `"output-300k-2026-03-24"`

  - `"user-profiles-2026-03-24"`

  - `"user-profiles-2026-08-18"`

  - `"user-profiles-2026-09-04"`

  - `"advisor-tool-2026-03-01"`

  - `"managed-agents-2026-04-01"`

  - `"dreaming-2026-04-21"`

  - `"thinking-token-count-2026-05-13"`

  - `"server-side-fallback-2026-06-01"`

  - `"server-side-fallback-2026-07-01"`

  - `"fallback-credit-2026-06-01"`

  - `"fallback-credit-2026-07-01"`

  - `"agent-memory-2026-07-22"`

  - `"mid-conversation-tool-changes-2026-07-01"`

  - `"compact-2026-01-12"`

  - `"computer-use-2025-11-24"`

  - `"mcp-tunnels-2026-06-22"`

  - `"structured-outputs-2025-11-13"`

  - `"task-budgets-2026-03-13"`

  - `"thinking-display-updates-2026-08-18"`

  - `"mid-conversation-output-config-2026-07-01"`

  - `"thinking-binding-controls-2026-08-01"`

  - `"mid-conversation-system-clear-at-2026-08-21"`

  - `"compact-2026-09-04"`

  - `"inline-tools-2026-09-15"`

  - `"mcp-client-2026-09-15"`

  - `"ce-plugins-2026-09-01"`

  - `"spend-limit-reads-2026-09-26"`

  - `"telemetry-destinations-2026-08-11"`

  - `"webhooks-2026-10-07"`

  - `"admin-user-sign-out-2026-10-08"`

  - `"message-threads-2026-08-12"`

  - `"analytics-usage-cost-2026-08-24"`

  - `"experimental-claude-tag-2026-10-21"`

  - `"admin-ip-allowlist-2026-10-22"`

  - `"ce-claude-code-managed-settings-2026-10-06"`

  - `"ce-connectors-2026-09-16"`

  - `"ce-project-tags-2026-10-09"`

  - `"efs-2026-10-01"`

  - `"google-managed-data-controls-2026-09-01"`

  - `"mcp-client-2026-11-21"`

  - `"platform-efs-attestation-2026-11-05"`

  - `"resumption-2026-10-08"`

  - `"thinking-display-titles-2026-12-01"`

  - `"user-profiles-billing-2026-10-01"`

- `"anthropic-workspace-id": optional string`

  Optional header to select the Workspace for this request. The value is a Workspace ID (for example, `wrkspc_011CZkZaBF1tNoB5wlCeusgy`).

  Only needed for credentials that can act on more than one Workspace. A credential that belongs to a specific Workspace may omit it; if sent, it must match that Workspace.

## Body parameters

- `content: string or null`

  The UTF-8 text content of the new memory. Pass `""` to create an empty memory.

  The maximum size is 100 kB (102,400 bytes).

- `path: string`

  The path of the new memory, such as `/projects/foo/notes.md`. Paths are case-sensitive.

  A path starts with `/` and has 1 to 20 segments. A segment can't be empty and can't be `.` or `..`. A path can't contain control characters, format characters, or the line and paragraph separators U+2028 and U+2029. It must be in Unicode Normalization Form C and at most 1,024 bytes long.

  minLength: 2, maxLength: 1024, pattern: ^(/[^/ ]+)+$

## Returns

- `BetaManagedAgentsMemory object`

  A text document at a path inside a memory store.

  `content` is `null` when the response uses `view=basic`. `content_size_bytes` and `content_sha256` are always set, so you can detect changes without fetching the content. To retrieve, update, or delete a memory, pass its ID, which stays the same when its path changes.

  See the [memory guide](https://platform.claude.com/docs/en/managed-agents/memory?sdk=http#view-and-edit-memories) to learn more about working with memories.

  - `type: "memory"`

  - `id: string`

    The unique ID of the memory (`mem_...`). It stays the same when the memory's path changes.

    To retrieve, update, or delete the memory, pass this ID.

  - `content_sha256: string`

    Lowercase hex SHA-256 digest of the UTF-8 `content` bytes (64 characters). The server applies no normalization, so clients can compute the same hash locally for staleness checks and as the value for a `content_sha256` precondition on update. Always populated, regardless of `view`.

  - `content_size_bytes: number`

    The size of the memory's `content` in UTF-8 bytes. It is set regardless of `view`.

    format: int32

  - `created_at: string`

    When this memory was created, in RFC 3339 format.

    format: date-time

  - `memory_store_id: string`

    ID of the memory store this memory belongs to (a `memstore_...` value).

  - `memory_version_id: string`

    The ID of the memory version that holds the memory's current content (`memver_...`).

    Memory versions don't have a flag that marks the latest one. Compare their IDs with this field instead.

    See the [memory guide](https://platform.claude.com/docs/en/managed-agents/memory?sdk=http#audit-memory-changes) to learn more about memory versions.

  - `path: string`

    Hierarchical path of the memory within the store, e.g. `/projects/foo/notes.md`. Always starts with `/`. Paths are case-sensitive and unique within a store. Maximum 1,024 bytes.

  - `updated_at: string`

    When the memory was last changed, in RFC 3339.

    To find out who made the change, look at `created_by` on the memory version that `memory_version_id` references.

    format: date-time

  - `content: optional string or null`

    The memory's UTF-8 text content, or `null` when the response uses `view=basic`.

    The maximum size is 100 kB (102,400 bytes).

## Example

```bash
curl https://api.anthropic.com/v1/memory_stores/$MEMORY_STORE_ID/memories \
    -H 'Content-Type: application/json' \
    -H 'anthropic-version: 2026-10-21' \
    -H 'anthropic-beta: agent-memory-2026-07-22' \
    -H "Authorization: Bearer $ANTHROPIC_API_KEY" \
    -d '{
          "content": "content",
          "path": "/P"
        }'
```

### Response (200)

```json
{
  "id": "id",
  "content_sha256": "content_sha256",
  "content_size_bytes": 0,
  "created_at": "2019-12-27T18:11:19.117Z",
  "memory_store_id": "memory_store_id",
  "memory_version_id": "memory_version_id",
  "path": "path",
  "type": "memory",
  "updated_at": "2019-12-27T18:11:19.117Z",
  "content": "content"
}
```

## Example (Claude Platform on AWS)

```bash
curl https://aws-external-anthropic.$AWS_REGION.api.aws/v1/memory_stores/$MEMORY_STORE_ID/memories \
    -H 'Content-Type: application/json' \
    -H 'anthropic-version: 2026-10-21' \
    -H 'anthropic-beta: agent-memory-2026-07-22' \
    --aws-sigv4 "aws:amz:$AWS_REGION:aws-external-anthropic" \
    --user "$AWS_ACCESS_KEY_ID:$AWS_SECRET_ACCESS_KEY" \
    -H "x-amz-security-token: $AWS_SESSION_TOKEN" \
    -H "anthropic-workspace-id: $ANTHROPIC_AWS_WORKSPACE_ID" \
    -d '{
          "content": "content",
          "path": "/P"
        }'
```

## Example (Google Cloud, Anthropic managed)

```bash
curl https://claude.googleapis.com/v1/projects/$ANTHROPIC_GOOGLE_CLOUD_PROJECT/locations/global/workspaces/$ANTHROPIC_GOOGLE_CLOUD_WORKSPACE_ID/invoke/v1/memory_stores/$MEMORY_STORE_ID/memories \
    -H 'Content-Type: application/json' \
    -H 'anthropic-version: 2026-10-21' \
    -H 'anthropic-beta: agent-memory-2026-07-22' \
    -H "Authorization: Bearer $(gcloud auth application-default print-access-token)" \
    -d '{
          "content": "content",
          "path": "/P"
        }'
```