---
title: Create a Memory Store (Amazon Bedrock)
url: https://platform.claude.com/docs/en/api/beta/bedrock/memory_stores/create
---

# Create a Memory Store (Amazon Bedrock)

**POST** `/anthropic/v1/memory_stores`

Create a Memory Store

## Headers

- `"anthropic-version": optional string`

  The version of the Claude API you want to use.

  Read more about versioning and our version history [here](https://platform.claude.com/docs/en/api/versioning?sdk=http).

- `"anthropic-beta": optional array of AnthropicBeta`

  This endpoint is in beta: requests must send `managed-agents-2026-04-01` in this header.

  - `string`

  - `"computer-use-2024-10-22"`

  - `"computer-use-2025-01-24"`

  - `"output-128k-2025-02-19"`

  - `"mcp-client-2025-04-04"`

  - `"mcp-client-2025-11-20"`

  - `"dev-full-thinking-2025-05-14"`

  - `"interleaved-thinking-2025-05-14"`

  - `"code-execution-2025-05-22"`

  - `"context-1m-2025-08-07"`

  - `"context-management-2025-06-27"`

  - `"model-context-window-exceeded-2025-08-26"`

  - `"fast-mode-2026-02-01"`

  - `"output-300k-2026-03-24"`

  - `"user-profiles-2026-03-24"`

  - `"user-profiles-2026-08-18"`

  - `"user-profiles-2026-09-04"`

  - `"advisor-tool-2026-03-01"`

  - `"managed-agents-2026-04-01"`

  - `"dreaming-2026-04-21"`

  - `"thinking-token-count-2026-05-13"`

  - `"server-side-fallback-2026-06-01"`

  - `"server-side-fallback-2026-07-01"`

  - `"fallback-credit-2026-06-01"`

  - `"fallback-credit-2026-07-01"`

  - `"agent-memory-2026-07-22"`

  - `"mid-conversation-tool-changes-2026-07-01"`

  - `"compact-2026-01-12"`

  - `"computer-use-2025-11-24"`

  - `"mcp-tunnels-2026-06-22"`

  - `"structured-outputs-2025-11-13"`

  - `"task-budgets-2026-03-13"`

  - `"thinking-display-updates-2026-08-18"`

  - `"mid-conversation-output-config-2026-07-01"`

  - `"thinking-binding-controls-2026-08-01"`

  - `"mid-conversation-system-clear-at-2026-08-21"`

  - `"compact-2026-09-04"`

  - `"inline-tools-2026-09-15"`

  - `"mcp-client-2026-09-15"`

  - `"ce-plugins-2026-09-01"`

  - `"spend-limit-reads-2026-09-26"`

  - `"telemetry-destinations-2026-08-11"`

  - `"webhooks-2026-10-07"`

  - `"admin-user-sign-out-2026-10-08"`

  - `"message-threads-2026-08-12"`

  - `"analytics-usage-cost-2026-08-24"`

  - `"experimental-claude-tag-2026-10-21"`

  - `"admin-ip-allowlist-2026-10-22"`

  - `"ce-claude-code-managed-settings-2026-10-06"`

  - `"ce-connectors-2026-09-16"`

  - `"ce-project-tags-2026-10-09"`

  - `"efs-2026-10-01"`

  - `"google-managed-data-controls-2026-09-01"`

  - `"mcp-client-2026-11-21"`

  - `"platform-efs-attestation-2026-11-05"`

  - `"resumption-2026-10-08"`

  - `"thinking-display-titles-2026-12-01"`

  - `"user-profiles-billing-2026-10-01"`

## Body parameters

- `name: string`

  The name of the memory store, 1 to 255 characters long, without control characters. Names don't have to be unique. Shown to the agent in sessions that attach the store.

  minLength: 1, maxLength: 255

- `backend: optional BetaManagedAgentsMemoryStoreBackend or null`

  Where the store's memories are kept. Omitted and null mean `{"type": "managed"}`. Can't be changed after create.

  - `BetaManagedAgentsManagedMemoryStoreBackend object`

    The service manages the memories. You supply no S3 bucket, and nothing is mounted in the sandbox.

    - `type: "managed"`

- `description: optional string`

  Free-text description of what the store contains, up to 1,024 characters. Shown to the agent in sessions that attach the store, so word it to be useful to the agent.

  maxLength: 1024

- `metadata: optional map[string]`

  Key-value pairs for your own use. At most 16 pairs, keys up to 64 characters, values up to 512 characters.

## Returns

- `BetaManagedAgentsBedrockMemoryStore object`

  A `memory_store` on Amazon Bedrock: a named container for agent memories. Attach a store to a session via `resources[]`.

  - `type: "memory_store"`

  - `id: string`

    The unique ID of the memory store (`memstore_...`). Use it to attach the store to a session.

    pattern: ^memstore_(local_)?[0-9A-Za-z]{24}$

  - `archived_at: string or null`

    When the memory store was archived. Null if it hasn't been.

    format: date-time

  - `backend: BetaManagedAgentsMemoryStoreBackend`

    Where the store's memories are kept. It never changes.

    - `BetaManagedAgentsManagedMemoryStoreBackend object`

      The service manages the memories. You supply no S3 bucket, and nothing is mounted in the sandbox.

      - `type: "managed"`

  - `created_at: string`

    When the memory store was created.

    format: date-time

  - `created_by: BetaManagedAgentsCallerIdentity or null`

    The caller that created the memory store. Null when no creator was recorded.

    - `BetaManagedAgentsPersonActor object`

      A person who signed in through an identity provider.

      - `type: "person_actor"`

      - `issuer: string`

        The person's identity provider.

        maxLength: 512

      - `subject: string`

        The person's subject at that identity provider.

        maxLength: 1024

    - `BetaManagedAgentsRoleActor object`

      An IAM role.

      - `type: "role_actor"`

      - `arn: string`

        The IAM role's ARN.

        maxLength: 768

      - `role_id: string`

        The IAM role's unique ID.

        maxLength: 128

    - `BetaManagedAgentsIAMUserActor object`

      An IAM user.

      - `type: "iam_user_actor"`

      - `arn: string`

        The IAM user's ARN at the time of the request. Renaming the user changes its ARN and not its ID.

        maxLength: 768

      - `iam_user_id: string`

        The IAM user's unique ID.

        maxLength: 128

    - `BetaManagedAgentsRootUserActor object`

      The root user of an AWS account.

      - `type: "root_user_actor"`

      - `arn: string`

        The root user's ARN.

        maxLength: 768

  - `description: string`

    Free-text description of what the store contains. Empty string when unset.

  - `metadata: map[string]`

    Key-value pairs for your own use.

  - `name: string`

    Human-readable name for the store.

  - `resource_arn: string or null`

    ARN of the memory store itself, not of an IAM role. It never changes. Null for a store that was created without one.

    maxLength: 512

  - `updated_at: string`

    When the memory store was last changed. Archiving the store sets it too, the first time only.

    format: date-time

## Example

```bash
curl https://bedrock.$AWS_REGION.amazonaws.com/anthropic/v1/memory_stores \
    -H 'Content-Type: application/json' \
    -H 'anthropic-version: 2026-10-21' \
    -H 'anthropic-beta: managed-agents-2026-04-01' \
    --aws-sigv4 "aws:amz:$AWS_REGION:bedrock" \
    --user "$AWS_ACCESS_KEY_ID:$AWS_SECRET_ACCESS_KEY" \
    -H "x-amz-security-token: $AWS_SESSION_TOKEN" \
    -d '{
          "name": "User Preferences",
          "description": "Per-user preferences and project context."
        }'
```

### Response (200)

```json
{
  "id": "memstore_01Wf3kQ8tZxB2mVr7HcJ4aNd",
  "archived_at": null,
  "backend": {
    "type": "managed"
  },
  "created_at": "2026-03-15T10:00:00Z",
  "created_by": {
    "arn": "arn:aws:iam::111122223333:role/ExampleRole",
    "role_id": "AROAEXAMPLEID",
    "type": "role_actor"
  },
  "description": "Per-user preferences and project context.",
  "metadata": {},
  "name": "User Preferences",
  "resource_arn": null,
  "type": "memory_store",
  "updated_at": "2026-03-15T10:00:00Z"
}
```