---
title: Create a Memory Store
url: https://platform.claude.com/docs/en/api/beta/memory_stores/create
---

# Create a Memory Store

See the [Amazon Bedrock version](/docs/en/api/http/beta/bedrock/memory_stores/create.md) of this page.

**POST** `/v1/memory_stores`

Create a Memory Store

## Headers

- `"anthropic-version": optional string`

  The version of the Claude API you want to use.

  Read more about versioning and our version history [here](https://platform.claude.com/docs/en/api/versioning?sdk=http).

- `"anthropic-beta": optional array of AnthropicBeta`

  This endpoint is in beta: requests must send `agent-memory-2026-07-22` or `managed-agents-2026-04-01` in this header.

  - `string`

  - `"computer-use-2024-10-22"`

  - `"computer-use-2025-01-24"`

  - `"output-128k-2025-02-19"`

  - `"mcp-client-2025-04-04"`

  - `"mcp-client-2025-11-20"`

  - `"dev-full-thinking-2025-05-14"`

  - `"interleaved-thinking-2025-05-14"`

  - `"code-execution-2025-05-22"`

  - `"context-1m-2025-08-07"`

  - `"context-management-2025-06-27"`

  - `"model-context-window-exceeded-2025-08-26"`

  - `"fast-mode-2026-02-01"`

  - `"output-300k-2026-03-24"`

  - `"user-profiles-2026-03-24"`

  - `"user-profiles-2026-08-18"`

  - `"user-profiles-2026-09-04"`

  - `"advisor-tool-2026-03-01"`

  - `"managed-agents-2026-04-01"`

  - `"dreaming-2026-04-21"`

  - `"thinking-token-count-2026-05-13"`

  - `"server-side-fallback-2026-06-01"`

  - `"server-side-fallback-2026-07-01"`

  - `"fallback-credit-2026-06-01"`

  - `"fallback-credit-2026-07-01"`

  - `"agent-memory-2026-07-22"`

  - `"mid-conversation-tool-changes-2026-07-01"`

  - `"compact-2026-01-12"`

  - `"computer-use-2025-11-24"`

  - `"mcp-tunnels-2026-06-22"`

  - `"structured-outputs-2025-11-13"`

  - `"task-budgets-2026-03-13"`

  - `"thinking-display-updates-2026-08-18"`

  - `"mid-conversation-output-config-2026-07-01"`

  - `"thinking-binding-controls-2026-08-01"`

  - `"mid-conversation-system-clear-at-2026-08-21"`

  - `"compact-2026-09-04"`

  - `"inline-tools-2026-09-15"`

  - `"mcp-client-2026-09-15"`

  - `"ce-plugins-2026-09-01"`

  - `"spend-limit-reads-2026-09-26"`

  - `"telemetry-destinations-2026-08-11"`

  - `"webhooks-2026-10-07"`

  - `"admin-user-sign-out-2026-10-08"`

  - `"message-threads-2026-08-12"`

  - `"analytics-usage-cost-2026-08-24"`

  - `"experimental-claude-tag-2026-10-21"`

  - `"admin-ip-allowlist-2026-10-22"`

  - `"ce-claude-code-managed-settings-2026-10-06"`

  - `"ce-connectors-2026-09-16"`

  - `"ce-project-tags-2026-10-09"`

  - `"efs-2026-10-01"`

  - `"google-managed-data-controls-2026-09-01"`

  - `"mcp-client-2026-11-21"`

  - `"platform-efs-attestation-2026-11-05"`

  - `"resumption-2026-10-08"`

  - `"thinking-display-titles-2026-12-01"`

  - `"user-profiles-billing-2026-10-01"`

- `"anthropic-workspace-id": optional string`

  Optional header to select the Workspace for this request. The value is a Workspace ID (for example, `wrkspc_011CZkZaBF1tNoB5wlCeusgy`).

  Only needed for credentials that can act on more than one Workspace. A credential that belongs to a specific Workspace may omit it; if sent, it must match that Workspace.

## Body parameters

- `name: string`

  The name of the memory store, 1 to 255 characters long, without control characters. Names don't have to be unique in a workspace.

  In a session, the store's directory under `/mnt/memory/` is based on this name. The name is lowercased and every run of characters other than ASCII letters and digits becomes one hyphen. The session's memory store resource gives the exact path in `mount_path`.

  See the [memory guide](https://platform.claude.com/docs/en/managed-agents/memory?sdk=http#how-the-agent-accesses-memory) to learn more about how agents access memory stores.

  minLength: 1, maxLength: 255

- `description: optional string`

  Free-text description of what the store contains, up to 1,024 characters. Included in the agent's system prompt when the store is attached, so word it to be useful to the agent.

  maxLength: 1024

- `metadata: optional map[string]`

  Key-value pairs for your own use, such as the end user that the store belongs to. The agent doesn't see them.

  A store has at most 16 pairs. Keys are 1 to 64 characters long and values at most 512 characters.

## Returns

- `BetaManagedAgentsMemoryStore object`

  A `memory_store`: a named container for agent memories, scoped to a workspace. Attach a store to a session via `resources[]` to mount it as a directory the agent can read and write.

  - `type: "memory_store"`

  - `id: string`

    The unique ID of the memory store (`memstore_...`). Use it to attach the store to a session.

  - `archived_at: string or null`

    When the memory store was archived, in RFC 3339, or `null` if it hasn't been.

    Archiving can't be undone. An archived store can't be attached to new sessions. You can't create or update its memories or update the store. You can still read and delete its memories, redact their versions, and delete the store.

    See the [memory guide](https://platform.claude.com/docs/en/managed-agents/memory?sdk=http#archive-a-store) to learn more about archiving.

    format: date-time

  - `created_at: string`

    When the memory store was created, in RFC 3339.

    format: date-time

  - `description: string`

    Free-text description of what the store contains, up to 1,024 characters. Included in the agent's system prompt when the store is attached, so word it to be useful to the agent. Empty string when unset.

  - `metadata: map[string]`

    Key-value pairs for your own use, such as the end user that the store belongs to.

    A store has at most 16 pairs. Keys are 1 to 64 characters long and values at most 512 characters. You can't filter lists by metadata.

  - `name: string`

    Human-readable name for the store. 1–255 characters. The store's mount-path slug under `/mnt/memory/` is derived from this name.

  - `updated_at: string`

    When the memory store was last changed, in RFC 3339.

    Changing its `name`, `description`, or `metadata` updates it. Archiving the store does too. Changes to the store's memories don't.

    format: date-time

## Example

```bash
curl https://api.anthropic.com/v1/memory_stores \
    -H 'Content-Type: application/json' \
    -H 'anthropic-version: 2026-10-21' \
    -H 'anthropic-beta: agent-memory-2026-07-22' \
    -H "Authorization: Bearer $ANTHROPIC_API_KEY" \
    -d '{
          "name": "x"
        }'
```

### Response (200)

```json
{
  "id": "id",
  "archived_at": "2019-12-27T18:11:19.117Z",
  "created_at": "2019-12-27T18:11:19.117Z",
  "description": "description",
  "metadata": {
    "foo": "string"
  },
  "name": "name",
  "type": "memory_store",
  "updated_at": "2019-12-27T18:11:19.117Z"
}
```

## Example (Claude Platform on AWS)

```bash
curl https://aws-external-anthropic.$AWS_REGION.api.aws/v1/memory_stores \
    -H 'Content-Type: application/json' \
    -H 'anthropic-version: 2026-10-21' \
    -H 'anthropic-beta: agent-memory-2026-07-22' \
    --aws-sigv4 "aws:amz:$AWS_REGION:aws-external-anthropic" \
    --user "$AWS_ACCESS_KEY_ID:$AWS_SECRET_ACCESS_KEY" \
    -H "x-amz-security-token: $AWS_SESSION_TOKEN" \
    -H "anthropic-workspace-id: $ANTHROPIC_AWS_WORKSPACE_ID" \
    -d '{
          "name": "x"
        }'
```

## Example (Google Cloud, Anthropic managed)

```bash
curl https://claude.googleapis.com/v1/projects/$ANTHROPIC_GOOGLE_CLOUD_PROJECT/locations/global/workspaces/$ANTHROPIC_GOOGLE_CLOUD_WORKSPACE_ID/invoke/v1/memory_stores \
    -H 'Content-Type: application/json' \
    -H 'anthropic-version: 2026-10-21' \
    -H 'anthropic-beta: agent-memory-2026-07-22' \
    -H "Authorization: Bearer $(gcloud auth application-default print-access-token)" \
    -d '{
          "name": "x"
        }'
```