---
title: Create a Message
url: https://platform.claude.com/docs/en/api/beta/messages/create
---

# Create a Message

**POST** `/v1/messages`

Send a structured list of input messages with text and/or image content, and the model will generate the next message in the conversation.

The Messages API can be used for either single queries or stateless multi-turn conversations.

Learn more about the Messages API in our [user guide](https://platform.claude.com/docs/en/get-started?sdk=http)

## Headers

- `"anthropic-version": optional string`

  The version of the Claude API you want to use.

  Read more about versioning and our version history [here](https://platform.claude.com/docs/en/api/versioning?sdk=http).

- `"anthropic-beta": optional array of AnthropicBeta`

  Optional header to specify the beta version(s) you want to use.

  - `string`

  - `"computer-use-2024-10-22"`

  - `"computer-use-2025-01-24"`

  - `"output-128k-2025-02-19"`

  - `"mcp-client-2025-04-04"`

  - `"mcp-client-2025-11-20"`

  - `"dev-full-thinking-2025-05-14"`

  - `"interleaved-thinking-2025-05-14"`

  - `"code-execution-2025-05-22"`

  - `"context-1m-2025-08-07"`

  - `"context-management-2025-06-27"`

  - `"model-context-window-exceeded-2025-08-26"`

  - `"fast-mode-2026-02-01"`

  - `"output-300k-2026-03-24"`

  - `"user-profiles-2026-03-24"`

  - `"user-profiles-2026-08-18"`

  - `"user-profiles-2026-09-04"`

  - `"advisor-tool-2026-03-01"`

  - `"managed-agents-2026-04-01"`

  - `"dreaming-2026-04-21"`

  - `"thinking-token-count-2026-05-13"`

  - `"server-side-fallback-2026-06-01"`

  - `"server-side-fallback-2026-07-01"`

  - `"fallback-credit-2026-06-01"`

  - `"fallback-credit-2026-07-01"`

  - `"agent-memory-2026-07-22"`

  - `"mid-conversation-tool-changes-2026-07-01"`

  - `"compact-2026-01-12"`

  - `"computer-use-2025-11-24"`

  - `"mcp-tunnels-2026-06-22"`

  - `"structured-outputs-2025-11-13"`

  - `"task-budgets-2026-03-13"`

  - `"thinking-display-updates-2026-08-18"`

  - `"mid-conversation-output-config-2026-07-01"`

  - `"thinking-binding-controls-2026-08-01"`

  - `"mid-conversation-system-clear-at-2026-08-21"`

  - `"compact-2026-09-04"`

  - `"inline-tools-2026-09-15"`

  - `"mcp-client-2026-09-15"`

  - `"ce-plugins-2026-09-01"`

  - `"spend-limit-reads-2026-09-26"`

  - `"telemetry-destinations-2026-08-11"`

  - `"webhooks-2026-10-07"`

  - `"admin-user-sign-out-2026-10-08"`

  - `"message-threads-2026-08-12"`

  - `"analytics-usage-cost-2026-08-24"`

  - `"experimental-claude-tag-2026-10-21"`

  - `"admin-ip-allowlist-2026-10-22"`

  - `"ce-claude-code-managed-settings-2026-10-06"`

  - `"ce-connectors-2026-09-16"`

  - `"ce-project-tags-2026-10-09"`

  - `"efs-2026-10-01"`

  - `"google-managed-data-controls-2026-09-01"`

  - `"mcp-client-2026-11-21"`

  - `"platform-efs-attestation-2026-11-05"`

  - `"resumption-2026-10-08"`

  - `"thinking-display-titles-2026-12-01"`

  - `"user-profiles-billing-2026-10-01"`

- `"anthropic-user-profile-id": optional string`

  The user profile ID to attribute this request to. Use when acting on behalf of a party other than your organization.

- `"anthropic-workspace-id": optional string`

  Optional header to select the Workspace for this request. The value is a Workspace ID (for example, `wrkspc_011CZkZaBF1tNoB5wlCeusgy`).

  Only needed for credentials that can act on more than one Workspace. A credential that belongs to a specific Workspace may omit it; if sent, it must match that Workspace.

## Body parameters

- `max_tokens: number`

  The maximum number of tokens to generate before stopping.

  Note that our models may stop _before_ reaching this maximum. The limit applies to each call to the requested model. A request that uses server tools can call the model more than once, so `usage.output_tokens` can exceed `max_tokens`.

  Set to `0` to populate the [prompt cache](https://platform.claude.com/docs/en/build-with-claude/prompt-caching?sdk=http#pre-warming-the-cache) without generating a response.

  Different models have different maximum values for this parameter.  See [models](https://platform.claude.com/docs/en/about-claude/models/overview?sdk=http) for details.

  minimum: 0

- `messages: array of BetaMessageParam`

  Input messages.

  Our models are trained to operate on alternating `user` and `assistant` conversational turns. When creating a new `Message`, you specify the prior conversational turns with the `messages` parameter, and the model then generates the next `Message` in the conversation. Consecutive `user` or `assistant` turns in your request will be combined into a single turn.

  Each input message must be an object with a `role` and `content`. You can specify a single `user`-role message, or you can include multiple `user` and `assistant` messages.

  If the final message uses the `assistant` role, the response content will continue immediately from the content in that message. This can be used to constrain part of the model's response. This is called prefill. On models that don't support prefill, creating a message that ends with a partial `assistant` response returns a 400 error. See [Prefill not supported](https://platform.claude.com/docs/en/api/errors?sdk=http#prefill-not-supported).

  Example with a single `user` message:

  ```json
  [{"role": "user", "content": "Hello, Claude"}]
  ```

  Example with multiple conversational turns:

  ```json
  [
    {"role": "user", "content": "Hello there."},
    {"role": "assistant", "content": "Hi, I'm Claude. How can I help you?"},
    {"role": "user", "content": "Can you explain LLMs in plain English?"},
  ]
  ```

  Example with a partially-filled response from Claude, for models that support prefill:

  ```json
  [
    {"role": "user", "content": "What's the Greek name for Sun? (A) Sol (B) Helios (C) Sun"},
    {"role": "assistant", "content": "The best answer is ("},
  ]
  ```

  Each input message `content` may be either a single `string` or an array of content blocks, where each block has a specific `type`. Using a `string` for `content` is shorthand for an array of one content block of type `"text"`. The following input messages are equivalent:

  ```json
  {"role": "user", "content": "Hello, Claude"}
  ```

  ```json
  {"role": "user", "content": [{"type": "text", "text": "Hello, Claude"}]}
  ```

  See [input examples](https://platform.claude.com/docs/en/build-with-claude/working-with-messages?sdk=http).

  Note that if you want to include a [system prompt](https://platform.claude.com/docs/en/build-with-claude/prompt-engineering/claude-prompting-best-practices?sdk=http#give-claude-a-role), you can use the top-level `system` parameter.

  There is a limit of 100,000 messages in a single request.

  - `BetaUserMessageParam object`

    - `content: BetaMessageContentParam`

      - `string`

      - `array of BetaContentBlockParam`

        - `BetaTextBlockParam object`

          - `type: "text"`

          - `text: string`

            minLength: 1

          - `cache_control: optional BetaCacheControlEphemeral or null`

            Create a cache control breakpoint at this content block.

            - `type: "ephemeral"`

            - `ttl: optional "5m" or "1h"`

              The time-to-live for the cache control breakpoint.

              This may be one the following values:

              - `5m`: 5 minutes
              - `1h`: 1 hour

              Defaults to `5m`. See [prompt caching pricing](https://platform.claude.com/docs/en/build-with-claude/prompt-caching?sdk=http) for details.

              - `"5m"`

              - `"1h"`

          - `citations: optional array of BetaTextCitationParam or null`

            - `BetaCitationCharLocationParam object`

              - `type: "char_location"`

              - `cited_text: string`

              - `document_index: number`

                minimum: 0

              - `document_title: string or null`

                minLength: 1, maxLength: 500

              - `end_char_index: number`

              - `start_char_index: number`

                minimum: 0

            - `BetaCitationPageLocationParam object`

              - `type: "page_location"`

              - `cited_text: string`

              - `document_index: number`

                minimum: 0

              - `document_title: string or null`

                minLength: 1, maxLength: 500

              - `end_page_number: number`

              - `start_page_number: number`

                minimum: 1

            - `BetaCitationContentBlockLocationParam object`

              - `type: "content_block_location"`

              - `cited_text: string`

                The full text of the cited block range, concatenated.

                Always equals the contents of `content[start_block_index:end_block_index]` joined together. The text block is the minimal citable unit; this field is never a substring of a single block. Not counted toward output tokens, and not counted toward input tokens when sent back in subsequent turns.

              - `document_index: number`

                minimum: 0

              - `document_title: string or null`

                minLength: 1, maxLength: 500

              - `end_block_index: number`

                Exclusive 0-based end index of the cited block range in the source's `content` array.

                Always greater than `start_block_index`; a single-block citation has `end_block_index = start_block_index + 1`.

              - `start_block_index: number`

                0-based index of the first cited block in the source's `content` array.

                minimum: 0

            - `BetaCitationWebSearchResultLocationParam object`

              - `type: "web_search_result_location"`

              - `cited_text: string`

              - `encrypted_index: string`

              - `title: string or null`

                minLength: 1, maxLength: 512

              - `url: string`

                minLength: 1

            - `BetaCitationSearchResultLocationParam object`

              - `type: "search_result_location"`

              - `cited_text: string`

                The full text of the cited block range, concatenated.

                Always equals the contents of `content[start_block_index:end_block_index]` joined together. The text block is the minimal citable unit; this field is never a substring of a single block. Not counted toward output tokens, and not counted toward input tokens when sent back in subsequent turns.

              - `end_block_index: number`

                Exclusive 0-based end index of the cited block range in the source's `content` array.

                Always greater than `start_block_index`; a single-block citation has `end_block_index = start_block_index + 1`.

              - `search_result_index: number`

                0-based index of the cited search result among all `search_result` content blocks in the request, in the order they appear across messages and tool results.

                Counted separately from `document_index`; server-side web search results are not included in this count.

                minimum: 0

              - `source: string`

              - `start_block_index: number`

                0-based index of the first cited block in the source's `content` array.

                minimum: 0

              - `title: string or null`

        - `BetaImageBlockParam object`

          - `type: "image"`

          - `source: BetaBase64ImageSource or BetaURLImageSource or BetaFileImageSource`

            - `BetaBase64ImageSource object`

              - `type: "base64"`

              - `data: string`

                format: byte

              - `media_type: "image/jpeg" or "image/png" or "image/gif" or "image/webp"`

                - `"image/jpeg"`

                - `"image/png"`

                - `"image/gif"`

                - `"image/webp"`

            - `BetaURLImageSource object`

              - `type: "url"`

              - `url: string`

            - `BetaFileImageSource object`

              - `type: "file"`

              - `file_id: string`

          - `cache_control: optional BetaCacheControlEphemeral or null`

            Create a cache control breakpoint at this content block.

          - `transformations: optional BetaImageTransformationsParam or null`

            Configures the transformations the server applies to this image before the model observes it. Each key names a condition the server transforms images for; its value selects the transformation applied. Omitted keys keep their default behavior, and an empty object is equivalent to omitting the field.

            - `oversized_image: optional "downsize" or "error"`

              What the server does when this image exceeds the model's maximum image size. `"downsize"` (the default) scales the image down to fit, which changes the dimensions the model observes without telling you. `"error"` instead rejects the request with a 400 error naming the image's dimensions and the largest dimensions that fit, so you can scale the image deliberately — your image is never silently scaled down.

              - `"downsize"`

              - `"error"`

        - `BetaRequestDocumentBlock object`

          - `type: "document"`

          - `source: BetaBase64PDFSource or BetaPlainTextSource or BetaContentBlockSource or 2 more`

            - `BetaBase64PDFSource object`

              - `type: "base64"`

              - `data: string`

                format: byte

              - `media_type: "application/pdf"`

            - `BetaPlainTextSource object`

              - `type: "text"`

              - `data: string`

              - `media_type: "text/plain"`

            - `BetaContentBlockSource object`

              - `type: "content"`

              - `content: string or array of BetaContentBlockSourceContent`

                - `string`

                - `BetaContentBlockSourceContent = array of BetaContentBlockSourceContent`

                  - `BetaTextBlockParam object`

                  - `BetaImageBlockParam object`

            - `BetaURLPDFSource object`

              - `type: "url"`

              - `url: string`

            - `BetaFileDocumentSource object`

              - `type: "file"`

              - `file_id: string`

          - `cache_control: optional BetaCacheControlEphemeral or null`

            Create a cache control breakpoint at this content block.

          - `citations: optional BetaCitationsConfigParam or null`

            - `enabled: optional boolean`

          - `context: optional string or null`

            minLength: 1

          - `title: optional string or null`

            minLength: 1, maxLength: 500

        - `BetaSearchResultBlockParam object`

          - `type: "search_result"`

          - `content: array of BetaTextBlockParam`

            - `type: "text"`

            - `text: string`

              minLength: 1

            - `cache_control: optional BetaCacheControlEphemeral or null`

              Create a cache control breakpoint at this content block.

            - `citations: optional array of BetaTextCitationParam or null`

          - `source: string`

          - `title: string`

          - `cache_control: optional BetaCacheControlEphemeral or null`

            Create a cache control breakpoint at this content block.

          - `citations: optional BetaCitationsConfigParam`

        - `BetaThinkingBlockParam object`

          - `type: "thinking"`

          - `signature: string`

            The `signature` value of this thinking block, exactly as returned by the API in a previous response. Used to verify that the block was generated by Claude.

            Thinking blocks must be passed back unmodified and in their original order; a modified block results in a 400 `invalid_request_error`.

          - `thinking: string`

            The `thinking` text of this block as returned by the API.

        - `BetaRedactedThinkingBlockParam object`

          - `type: "redacted_thinking"`

          - `data: string`

            The `data` value of this redacted thinking block, exactly as returned by the API in a previous response. Opaque and encrypted; pass it back unchanged.

        - `BetaToolUseBlockParam object`

          - `type: "tool_use"`

          - `id: string`

            pattern: ^[a-zA-Z0-9_-]+$

          - `input: map[unknown]`

          - `name: string`

            minLength: 1, maxLength: 200

          - `cache_control: optional BetaCacheControlEphemeral or null`

            Create a cache control breakpoint at this content block.

          - `caller: optional BetaDirectCaller or BetaServerToolCaller or BetaServerToolCaller20260120`

            - `BetaDirectCaller object`

              Tool invocation directly from the model.

              - `type: "direct"`

            - `BetaServerToolCaller object`

              Tool invocation generated by a server-side tool.

              - `type: "code_execution_20250825"`

              - `tool_id: string`

                pattern: ^srvtoolu_[a-zA-Z0-9_]+$

            - `BetaServerToolCaller20260120 object`

              - `type: "code_execution_20260120"`

              - `tool_id: string`

                pattern: ^srvtoolu_[a-zA-Z0-9_]+$

          - `toolset_name: optional string or null`

            For a toolset member tool_use, the toolset family this member belongs to.

            minLength: 1, maxLength: 64, pattern: ^[a-zA-Z0-9_-]+$

        - `BetaToolResultBlockParam object`

          - `type: "tool_result"`

          - `tool_use_id: string`

            pattern: ^[a-zA-Z0-9_-]+$

          - `cache_control: optional BetaCacheControlEphemeral or null`

            Create a cache control breakpoint at this content block.

          - `content: optional string or array of BetaTextBlockParam or BetaImageBlockParam or BetaSearchResultBlockParam or 3 more`

            - `string`

            - `array of BetaTextBlockParam or BetaImageBlockParam or BetaSearchResultBlockParam or 3 more`

              - `BetaTextBlockParam object`

              - `BetaImageBlockParam object`

              - `BetaSearchResultBlockParam object`

              - `BetaRequestDocumentBlock object`

              - `BetaToolReferenceBlockParam object`

                Tool reference block that can be included in tool_result content.

                - `type: "tool_reference"`

                - `tool_name: string`

                  minLength: 1, maxLength: 256, pattern: ^[a-zA-Z0-9_-]{1,256}$

                - `cache_control: optional BetaCacheControlEphemeral or null`

                  Create a cache control breakpoint at this content block.

              - `BetaBrowserStateBlockParam object`

                The caller's browser state after a browser toolset member call —
                the full inventory of open tabs, which tab is active, and any side
                effects (tabs opened, download state changes) the call produced.

                At most one per `tool_result`, only on a non-error result answering a
                browser toolset member `tool_use`. The server renders the
                model-visible text from it; the model never sees the raw fields.

                - `type: "browser_state"`

                - `tabs: array of BetaBrowserStateTabEntry`

                  All tabs open in the browser after this call — the full inventory, not a delta. May be empty. Whenever non-empty, exactly one entry carries `active: true`.

                  maxItems: 100

                  - `tab_id: string`

                    The caller-assigned identifier for this tab, unique within the inventory.

                    minLength: 1, maxLength: 4096, pattern: ^[^\x00-\x1f\x7f-\x9f\u2028\u2029]*$

                  - `title: string`

                    The title of the page the tab is showing. May be empty.

                    maxLength: 4096, pattern: ^[^\x00-\x1f\x7f-\x9f\u2028\u2029]*$

                  - `url: string`

                    The URL of the page the tab is showing. May be empty.

                    maxLength: 4096, pattern: ^[^\x00-\x1f\x7f-\x9f\u2028\u2029]*$

                  - `active: optional boolean`

                    Whether this tab is the active tab after this call. Whenever `tabs` is non-empty, exactly one entry is marked `active: true`.

                - `cache_control: optional BetaCacheControlEphemeral or null`

                  Create a cache control breakpoint at this content block.

                - `state_changes: optional array of BetaBrowserStateChange or null`

                  Tabs opened and download state changes during this call. "Nothing to report" is expressed by omitting the field, never by an empty list.

                  minItems: 1, maxItems: 200

                  - `BetaBrowserStateChangeTabOpened object`

                    A tab this call's execution opened that remains open at its end —
                    the creation delta of the `tabs` inventory, not an event log.

                    Carries only the `tab_id`; the tab's `title` and `url` live on its
                    `tabs` entry, which must include the same `tab_id`. A tab opened
                    during a failed call gets no deferred `tab_opened`; it simply appears
                    in the next result's `tabs` inventory.

                    - `type: "tab_opened"`

                    - `tab_id: string`

                      The `tab_id` of the opened tab, present in `tabs`.

                      minLength: 1, maxLength: 4096, pattern: ^[^\x00-\x1f\x7f-\x9f\u2028\u2029]*$

                  - `BetaBrowserStateChangeDownloadStarted object`

                    A file download that started during this call.

                    - `type: "download_started"`

                    - `download_id: string`

                      The caller-assigned identifier for this download, stable across the state changes reporting it.

                      minLength: 1, maxLength: 4096, pattern: ^[^\x00-\x1f\x7f-\x9f\u2028\u2029]*$

                    - `url: string`

                      The final post-redirect URL the download was served from.

                      maxLength: 4096, pattern: ^[^\x00-\x1f\x7f-\x9f\u2028\u2029]*$

                  - `BetaBrowserStateChangeDownloadCompleted object`

                    A file download that finished during this call, reported with the
                    same `download_id` as its `download_started` — or without a prior
                    `download_started`, when the download finished during the call that
                    started it (at most one state change per `download_id` per result).

                    - `type: "download_completed"`

                    - `download_id: string`

                      The caller-assigned identifier for this download, stable across the state changes reporting it.

                      minLength: 1, maxLength: 4096, pattern: ^[^\x00-\x1f\x7f-\x9f\u2028\u2029]*$

                    - `url: string`

                      The final post-redirect URL the download was served from.

                      maxLength: 4096, pattern: ^[^\x00-\x1f\x7f-\x9f\u2028\u2029]*$

                    - `path: optional string or null`

                      Where the executor saved the file, on the executor's filesystem. Only included when another tool in the same environment can read the file at that path.

                      maxLength: 4096, pattern: ^[^\x00-\x1f\x7f-\x9f\u2028\u2029]*$

                    - `size_bytes: optional number or null`

                      The completed download's size.

                      minimum: 0

                  - `BetaBrowserStateChangeDownloadFailed object`

                    A file download that failed — or was cancelled — during this call.

                    - `type: "download_failed"`

                    - `download_id: string`

                      The caller-assigned identifier for this download, stable across the state changes reporting it.

                      minLength: 1, maxLength: 4096, pattern: ^[^\x00-\x1f\x7f-\x9f\u2028\u2029]*$

                    - `url: string`

                      The final post-redirect URL the download was served from.

                      maxLength: 4096, pattern: ^[^\x00-\x1f\x7f-\x9f\u2028\u2029]*$

                    - `error: optional string or null`

                      The failure or cancellation detail, when known.

                      maxLength: 4096, pattern: ^[^\x00-\x1f\x7f-\x9f\u2028\u2029]*$

          - `is_error: optional boolean`

          - `status: optional "running" or "completed" or "failed"`

            The state of the tool call after this result. `running` keeps the call open, so that later `user` messages can send more results for it. `running` works only for a call to a custom tool that the request defines, and only when the model made that call directly, not from code execution. The request must then declare the `wait_20261101` tool. `completed` and `failed` end the call, and `failed` means the same as `is_error: true`. `status` and `is_error` cannot be sent together. Without `status`, the call ends as `failed` if `is_error` is true, and as `completed` otherwise.

            - `"running"`

            - `"completed"`

            - `"failed"`

          - `toolset_name: optional string or null`

            For a toolset member tool_result, the toolset family of the paired tool_use.

            minLength: 1, maxLength: 64, pattern: ^[a-zA-Z0-9_-]+$

        - `BetaServerToolUseBlockParam object`

          - `type: "server_tool_use"`

          - `id: string`

            pattern: ^srvtoolu_[a-zA-Z0-9_]+$

          - `input: map[unknown]`

          - `name: "advisor" or "web_search" or "web_fetch" or 5 more`

            - `"advisor"`

            - `"web_search"`

            - `"web_fetch"`

            - `"code_execution"`

            - `"bash_code_execution"`

            - `"text_editor_code_execution"`

            - `"tool_search_tool_regex"`

            - `"tool_search_tool_bm25"`

          - `cache_control: optional BetaCacheControlEphemeral or null`

            Create a cache control breakpoint at this content block.

          - `caller: optional BetaDirectCaller or BetaServerToolCaller or BetaServerToolCaller20260120`

            - `BetaDirectCaller object`

              Tool invocation directly from the model.

            - `BetaServerToolCaller object`

              Tool invocation generated by a server-side tool.

            - `BetaServerToolCaller20260120 object`

        - `BetaWebSearchToolResultBlockParam object`

          - `type: "web_search_tool_result"`

          - `content: BetaWebSearchToolResultBlockParamContent`

            - `ResultBlock = array of BetaWebSearchResultBlockParam`

              - `type: "web_search_result"`

              - `encrypted_content: string`

              - `title: string`

              - `url: string`

              - `page_age: optional string or null`

            - `BetaWebSearchToolRequestErrorObject object`

              - `type: "web_search_tool_result_error"`

              - `error_code: BetaWebSearchToolResultErrorCode`

                - `"invalid_tool_input"`

                - `"unavailable"`

                - `"max_uses_exceeded"`

                - `"too_many_requests"`

                - `"query_too_long"`

                - `"request_too_large"`

          - `tool_use_id: string`

            pattern: ^srvtoolu_[a-zA-Z0-9_]+$

          - `cache_control: optional BetaCacheControlEphemeral or null`

            Create a cache control breakpoint at this content block.

          - `caller: optional BetaDirectCaller or BetaServerToolCaller or BetaServerToolCaller20260120`

            - `BetaDirectCaller object`

              Tool invocation directly from the model.

            - `BetaServerToolCaller object`

              Tool invocation generated by a server-side tool.

            - `BetaServerToolCaller20260120 object`

        - `BetaWebFetchToolResultBlockParam object`

          - `type: "web_fetch_tool_result"`

          - `content: BetaWebFetchToolResultErrorBlockParam or BetaWebFetchBlockParam`

            - `BetaWebFetchToolResultErrorBlockParam object`

              - `type: "web_fetch_tool_result_error"`

              - `error_code: BetaWebFetchToolResultErrorCode`

                - `"invalid_tool_input"`

                - `"url_too_long"`

                - `"url_not_allowed"`

                - `"url_not_in_prior_context"`

                - `"url_not_accessible"`

                - `"unsupported_content_type"`

                - `"too_many_requests"`

                - `"max_uses_exceeded"`

                - `"unavailable"`

                - `"content_too_large"`

            - `BetaWebFetchBlockParam object`

              - `type: "web_fetch_result"`

              - `content: BetaRequestDocumentBlock`

              - `url: string`

                Fetched content URL

              - `retrieved_at: optional string or null`

                ISO 8601 timestamp when the content was retrieved

          - `tool_use_id: string`

            pattern: ^srvtoolu_[a-zA-Z0-9_]+$

          - `cache_control: optional BetaCacheControlEphemeral or null`

            Create a cache control breakpoint at this content block.

          - `caller: optional BetaDirectCaller or BetaServerToolCaller or BetaServerToolCaller20260120`

            - `BetaDirectCaller object`

              Tool invocation directly from the model.

            - `BetaServerToolCaller object`

              Tool invocation generated by a server-side tool.

            - `BetaServerToolCaller20260120 object`

        - `BetaAdvisorToolResultBlockParam object`

          - `type: "advisor_tool_result"`

          - `content: BetaAdvisorToolResultErrorParam or BetaAdvisorResultBlockParam or BetaAdvisorRedactedResultBlockParam`

            - `BetaAdvisorToolResultErrorParam object`

              - `type: "advisor_tool_result_error"`

              - `error_code: "max_uses_exceeded" or "prompt_too_long" or "too_many_requests" or 4 more`

                - `"max_uses_exceeded"`

                - `"prompt_too_long"`

                - `"too_many_requests"`

                - `"overloaded"`

                - `"unavailable"`

                - `"execution_time_exceeded"`

                - `"model_not_found"`

            - `BetaAdvisorResultBlockParam object`

              - `type: "advisor_result"`

              - `text: string`

              - `stop_reason: optional string or null`

            - `BetaAdvisorRedactedResultBlockParam object`

              - `type: "advisor_redacted_result"`

              - `encrypted_content: string`

                Opaque blob produced by a prior response; must be round-tripped verbatim.

              - `stop_reason: optional string or null`

          - `tool_use_id: string`

            pattern: ^srvtoolu_[a-zA-Z0-9_]+$

          - `cache_control: optional BetaCacheControlEphemeral or null`

            Create a cache control breakpoint at this content block.

        - `BetaCodeExecutionToolResultBlockParam object`

          - `type: "code_execution_tool_result"`

          - `content: BetaCodeExecutionToolResultBlockParamContent`

            - `BetaCodeExecutionToolResultErrorParam object`

              - `type: "code_execution_tool_result_error"`

              - `error_code: BetaCodeExecutionToolResultErrorCode`

                - `"invalid_tool_input"`

                - `"unavailable"`

                - `"too_many_requests"`

                - `"execution_time_exceeded"`

            - `BetaCodeExecutionResultBlockParam object`

              - `type: "code_execution_result"`

              - `content: array of BetaCodeExecutionOutputBlockParam`

                - `type: "code_execution_output"`

                - `file_id: string`

              - `return_code: number`

              - `stderr: string`

              - `stdout: string`

            - `BetaEncryptedCodeExecutionResultBlockParam object`

              The output and exit code of Python code that Claude ran with the code execution tool, with standard output in encrypted form, sent back in a later request.

              - `type: "encrypted_code_execution_result"`

              - `content: array of BetaCodeExecutionOutputBlockParam`

                - `type: "code_execution_output"`

                - `file_id: string`

              - `encrypted_stdout: string`

              - `return_code: number`

              - `stderr: string`

          - `tool_use_id: string`

            pattern: ^srvtoolu_[a-zA-Z0-9_]+$

          - `cache_control: optional BetaCacheControlEphemeral or null`

            Create a cache control breakpoint at this content block.

        - `BetaBashCodeExecutionToolResultBlockParam object`

          - `type: "bash_code_execution_tool_result"`

          - `content: BetaBashCodeExecutionToolResultErrorParam or BetaBashCodeExecutionResultBlockParam`

            - `BetaBashCodeExecutionToolResultErrorParam object`

              - `type: "bash_code_execution_tool_result_error"`

              - `error_code: "invalid_tool_input" or "unavailable" or "too_many_requests" or 2 more`

                - `"invalid_tool_input"`

                - `"unavailable"`

                - `"too_many_requests"`

                - `"execution_time_exceeded"`

                - `"output_file_too_large"`

            - `BetaBashCodeExecutionResultBlockParam object`

              - `type: "bash_code_execution_result"`

              - `content: array of BetaBashCodeExecutionOutputBlockParam`

                - `type: "bash_code_execution_output"`

                - `file_id: string`

              - `return_code: number`

              - `stderr: string`

              - `stdout: string`

          - `tool_use_id: string`

            pattern: ^srvtoolu_[a-zA-Z0-9_]+$

          - `cache_control: optional BetaCacheControlEphemeral or null`

            Create a cache control breakpoint at this content block.

        - `BetaTextEditorCodeExecutionToolResultBlockParam object`

          - `type: "text_editor_code_execution_tool_result"`

          - `content: BetaTextEditorCodeExecutionToolResultErrorParam or BetaTextEditorCodeExecutionViewResultBlockParam or BetaTextEditorCodeExecutionCreateResultBlockParam or BetaTextEditorCodeExecutionStrReplaceResultBlockParam`

            - `BetaTextEditorCodeExecutionToolResultErrorParam object`

              - `type: "text_editor_code_execution_tool_result_error"`

              - `error_code: "invalid_tool_input" or "unavailable" or "too_many_requests" or 2 more`

                - `"invalid_tool_input"`

                - `"unavailable"`

                - `"too_many_requests"`

                - `"execution_time_exceeded"`

                - `"file_not_found"`

              - `error_message: optional string or null`

            - `BetaTextEditorCodeExecutionViewResultBlockParam object`

              - `type: "text_editor_code_execution_view_result"`

              - `content: string`

              - `file_type: "text" or "image" or "pdf"`

                - `"text"`

                - `"image"`

                - `"pdf"`

              - `num_lines: optional number or null`

              - `start_line: optional number or null`

              - `total_lines: optional number or null`

            - `BetaTextEditorCodeExecutionCreateResultBlockParam object`

              - `type: "text_editor_code_execution_create_result"`

              - `is_file_update: boolean`

            - `BetaTextEditorCodeExecutionStrReplaceResultBlockParam object`

              - `type: "text_editor_code_execution_str_replace_result"`

              - `lines: optional array of string or null`

              - `new_lines: optional number or null`

              - `new_start: optional number or null`

              - `old_lines: optional number or null`

              - `old_start: optional number or null`

          - `tool_use_id: string`

            pattern: ^srvtoolu_[a-zA-Z0-9_]+$

          - `cache_control: optional BetaCacheControlEphemeral or null`

            Create a cache control breakpoint at this content block.

        - `BetaToolSearchToolResultBlockParam object`

          - `type: "tool_search_tool_result"`

          - `content: BetaToolSearchToolResultErrorParam or BetaToolSearchToolSearchResultBlockParam`

            - `BetaToolSearchToolResultErrorParam object`

              - `type: "tool_search_tool_result_error"`

              - `error_code: "invalid_tool_input" or "unavailable" or "too_many_requests" or "execution_time_exceeded"`

                - `"invalid_tool_input"`

                - `"unavailable"`

                - `"too_many_requests"`

                - `"execution_time_exceeded"`

              - `error_message: optional string or null`

            - `BetaToolSearchToolSearchResultBlockParam object`

              - `type: "tool_search_tool_search_result"`

              - `tool_references: array of BetaToolReferenceBlockParam`

                - `type: "tool_reference"`

                - `tool_name: string`

                  minLength: 1, maxLength: 256, pattern: ^[a-zA-Z0-9_-]{1,256}$

                - `cache_control: optional BetaCacheControlEphemeral or null`

                  Create a cache control breakpoint at this content block.

          - `tool_use_id: string`

            pattern: ^srvtoolu_[a-zA-Z0-9_]+$

          - `cache_control: optional BetaCacheControlEphemeral or null`

            Create a cache control breakpoint at this content block.

        - `BetaMCPToolUseBlockParam object`

          - `type: "mcp_tool_use"`

          - `id: string`

            pattern: ^[a-zA-Z0-9_-]+$

          - `input: map[unknown]`

          - `name: string`

          - `server_name: string`

            The name of the MCP server

          - `cache_control: optional BetaCacheControlEphemeral or null`

            Create a cache control breakpoint at this content block.

        - `BetaRequestMCPToolResultBlockParam object`

          - `type: "mcp_tool_result"`

          - `tool_use_id: string`

            pattern: ^[a-zA-Z0-9_-]+$

          - `cache_control: optional BetaCacheControlEphemeral or null`

            Create a cache control breakpoint at this content block.

          - `content: optional string or array of BetaMCPToolResultContentParam`

            - `string`

            - `BetaMCPToolResultBlockParamContent = array of BetaMCPToolResultContentParam`

              - `BetaTextBlockParam object`

              - `BetaMCPToolResultImageBlockParam object`

                An image from an MCP tool's result, sent back from an earlier response.

                - `type: "image"`

                - `source: BetaBase64ImageSource`

                  The image's media type and base64 data.

                  - `BetaBase64ImageSource object`

                - `transformations: optional BetaImageTransformationsParam or null`

                  Configures the transformations the server applies to this image before the model observes it.

          - `is_error: optional boolean`

        - `BetaContainerUploadBlockParam object`

          A content block that represents a file to be uploaded to the container
          Files uploaded via this block will be available in the container's input directory.

          - `type: "container_upload"`

          - `file_id: string`

          - `cache_control: optional BetaCacheControlEphemeral or null`

            Create a cache control breakpoint at this content block.

        - `BetaCompactionBlockParam object`

          A compaction block containing summary of previous context.

          Users should round-trip these blocks from responses to subsequent requests
          to maintain context across compaction boundaries.

          When content is None, the block represents a failed compaction. The server
          treats these as no-ops. Empty string content is not allowed.

          - `type: "compaction"`

          - `cache_control: optional BetaCacheControlEphemeral or null`

            Create a cache control breakpoint at this content block.

          - `content: optional string or null`

            Summary of previously compacted content, or null if compaction failed

          - `encrypted_content: optional string or null`

            Opaque metadata from prior compaction, to be round-tripped verbatim

          - `signature: optional string or null`

            The block's signature as returned, to be sent back verbatim

          - `tool_changes: optional array of BetaRequestToolAdditionBlock or BetaRequestToolRemovalBlock or null`

            The tool changes of the compacted range, as the server returned them on this block: the `tool_addition` and `tool_removal` entries that take the request's `tools` to the tool set in effect at the end of the range. Send them back unchanged with the block.

            - `BetaRequestToolAdditionBlock object`

              Mid-conversation directive to make a tool available.

              `tool` is a reference to a tool (or MCP toolset) declared in the
              request's `tools`. Under the `inline-tools-2026-09-15` beta it may
              instead be a reference to a tool defined earlier in `messages`, or a
              `tool_definition` object that carries an inline tool definition in
              `definition` (the same object a `tools` entry holds). An `mcp_toolset`
              definition also requires `mcp-client-2026-09-15` or a later MCP beta. The tool is
              offered to the model from this point in the conversation onward.

              - `type: "tool_addition"`

              - `tool: BetaToolChangeToolReference or BetaToolChangeMCPToolReference or BetaToolChangeMCPToolsetReference or BetaToolChangeToolDefinitionParam`

                - `BetaToolChangeToolReference object`

                  Reference to a single tool, by the name the model uses to call it: a
                  tool declared in `tools` or defined by an earlier `tool_addition`
                  block. Does not accept the composed `{server}_{name}` form the server
                  assigns to MCP-resolved tools; use `mcp_tool_reference` or
                  `mcp_toolset_reference` for those.

                  - `type: "tool_reference"`

                  - `name: string`

                    pattern: ^[a-zA-Z0-9_-]{1,128}$

                - `BetaToolChangeMCPToolReference object`

                  Reference to a single MCP tool by its server and remote name; the
                  same `server_name`/`name` pair `mcp_tool_use` carries.

                  - `type: "mcp_tool_reference"`

                  - `name: string`

                  - `server_name: string`

                - `BetaToolChangeMCPToolsetReference object`

                  Reference to every tool in the named MCP server's toolset.

                  - `type: "mcp_toolset_reference"`

                  - `server_name: string`

                - `BetaToolChangeToolDefinitionParam object`

                  A tool defined by value: `definition` is a `tools` entry (any kind
                  `tools` accepts, an MCP toolset included). An `mcp_toolset` given here
                  also requires `mcp-client-2026-09-15` or a later MCP beta.

                  - `type: "tool_definition"`

                  - `definition: BetaToolUnion`

                    - `BetaTool object`

                      - `type: optional "custom" or null`

                      - `input_schema: object`

                        [JSON schema](https://json-schema.org/draft/2020-12) for this tool's input.

                        This defines the shape of the `input` that your tool accepts and that the model will produce.

                        - `type: "object"`

                        - `properties: optional map[unknown] or null`

                        - `required: optional array of string or null`

                      - `name: string`

                        Name of the tool.

                        This is how the tool will be called by the model and in `tool_use` blocks.

                        minLength: 1, maxLength: 128, pattern: ^[a-zA-Z0-9_-]{1,128}$

                      - `allowed_callers: optional array of "direct" or "code_execution_20250825" or "code_execution_20260120" or "code_execution_20260521"`

                        - `"direct"`

                        - `"code_execution_20250825"`

                        - `"code_execution_20260120"`

                        - `"code_execution_20260521"`

                      - `cache_control: optional BetaCacheControlEphemeral or null`

                        Create a cache control breakpoint at this content block.

                      - `defer_loading: optional boolean`

                        If true, tool will not be included in initial system prompt. Only loaded when returned via tool_reference from tool search.

                      - `description: optional string`

                        Description of what this tool does.

                        Tool descriptions should be as detailed as possible. The more information that the model has about what the tool is and how to use it, the better it will perform. You can use natural language descriptions to reinforce important aspects of the tool input JSON schema.

                      - `eager_input_streaming: optional boolean or null`

                        Enable eager input streaming for this tool. When true, tool input parameters will be streamed incrementally as they are generated, and types will be inferred on-the-fly rather than buffering the full JSON output. When false, streaming is disabled for this tool even if the fine-grained-tool-streaming beta is active. When null (default), uses the default behavior based on beta headers.

                      - `input_examples: optional array of map[unknown]`

                      - `strict: optional boolean`

                        When true, guarantees schema validation on tool names and inputs

                    - `BetaToolBash20241022 object`

                      - `type: "bash_20241022"`

                      - `name: "bash"`

                        Name of the tool.

                        This is how the tool will be called by the model and in `tool_use` blocks.

                      - `allowed_callers: optional array of "direct" or "code_execution_20250825" or "code_execution_20260120" or "code_execution_20260521"`

                        - `"direct"`

                        - `"code_execution_20250825"`

                        - `"code_execution_20260120"`

                        - `"code_execution_20260521"`

                      - `cache_control: optional BetaCacheControlEphemeral or null`

                        Create a cache control breakpoint at this content block.

                      - `defer_loading: optional boolean`

                        If true, tool will not be included in initial system prompt. Only loaded when returned via tool_reference from tool search.

                      - `input_examples: optional array of map[unknown]`

                      - `strict: optional boolean`

                        When true, guarantees schema validation on tool names and inputs

                    - `BetaToolBash20250124 object`

                      - `type: "bash_20250124"`

                      - `name: "bash"`

                        Name of the tool.

                        This is how the tool will be called by the model and in `tool_use` blocks.

                      - `allowed_callers: optional array of "direct" or "code_execution_20250825" or "code_execution_20260120" or "code_execution_20260521"`

                        - `"direct"`

                        - `"code_execution_20250825"`

                        - `"code_execution_20260120"`

                        - `"code_execution_20260521"`

                      - `cache_control: optional BetaCacheControlEphemeral or null`

                        Create a cache control breakpoint at this content block.

                      - `defer_loading: optional boolean`

                        If true, tool will not be included in initial system prompt. Only loaded when returned via tool_reference from tool search.

                      - `input_examples: optional array of map[unknown]`

                      - `strict: optional boolean`

                        When true, guarantees schema validation on tool names and inputs

                    - `BetaCodeExecutionTool20250522 object`

                      - `type: "code_execution_20250522"`

                      - `name: "code_execution"`

                        Name of the tool.

                        This is how the tool will be called by the model and in `tool_use` blocks.

                      - `allowed_callers: optional array of "direct" or "code_execution_20250825" or "code_execution_20260120" or "code_execution_20260521"`

                        - `"direct"`

                        - `"code_execution_20250825"`

                        - `"code_execution_20260120"`

                        - `"code_execution_20260521"`

                      - `cache_control: optional BetaCacheControlEphemeral or null`

                        Create a cache control breakpoint at this content block.

                      - `defer_loading: optional boolean`

                        If true, tool will not be included in initial system prompt. Only loaded when returned via tool_reference from tool search.

                      - `strict: optional boolean`

                        When true, guarantees schema validation on tool names and inputs

                    - `BetaCodeExecutionTool20250825 object`

                      - `type: "code_execution_20250825"`

                      - `name: "code_execution"`

                        Name of the tool.

                        This is how the tool will be called by the model and in `tool_use` blocks.

                      - `allowed_callers: optional array of "direct" or "code_execution_20250825" or "code_execution_20260120" or "code_execution_20260521"`

                        - `"direct"`

                        - `"code_execution_20250825"`

                        - `"code_execution_20260120"`

                        - `"code_execution_20260521"`

                      - `cache_control: optional BetaCacheControlEphemeral or null`

                        Create a cache control breakpoint at this content block.

                      - `defer_loading: optional boolean`

                        If true, tool will not be included in initial system prompt. Only loaded when returned via tool_reference from tool search.

                      - `strict: optional boolean`

                        When true, guarantees schema validation on tool names and inputs

                    - `BetaCodeExecutionTool20260120 object`

                      A `tools` entry for the code execution tool, version `code_execution_20260120`. It adds REPL state persistence to version `code_execution_20250825`.

                      REPL state persistence applies with programmatic tool calling. With it, the Python interpreter state, such as variable bindings, persists across requests that reuse the container.

                      See the [code execution tool guide](https://platform.claude.com/docs/en/agents-and-tools/tool-use/code-execution-tool?sdk=http#tool-versions) to learn what each tool version adds.

                      - `type: "code_execution_20260120"`

                      - `name: "code_execution"`

                        Name of the tool.

                        This is how the tool will be called by the model and in `tool_use` blocks.

                      - `allowed_callers: optional array of "direct" or "code_execution_20250825" or "code_execution_20260120" or "code_execution_20260521"`

                        - `"direct"`

                        - `"code_execution_20250825"`

                        - `"code_execution_20260120"`

                        - `"code_execution_20260521"`

                      - `cache_control: optional BetaCacheControlEphemeral or null`

                        Create a cache control breakpoint at this content block.

                      - `defer_loading: optional boolean`

                        If true, tool will not be included in initial system prompt. Only loaded when returned via tool_reference from tool search.

                      - `strict: optional boolean`

                        When true, guarantees schema validation on tool names and inputs

                    - `BetaCodeExecutionTool20260521 object`

                      Code execution tool with REPL state persistence.

                      - `type: "code_execution_20260521"`

                      - `name: "code_execution"`

                        Name of the tool.

                        This is how the tool will be called by the model and in `tool_use` blocks.

                      - `allowed_callers: optional array of "direct" or "code_execution_20250825" or "code_execution_20260120" or "code_execution_20260521"`

                        - `"direct"`

                        - `"code_execution_20250825"`

                        - `"code_execution_20260120"`

                        - `"code_execution_20260521"`

                      - `cache_control: optional BetaCacheControlEphemeral or null`

                        Create a cache control breakpoint at this content block.

                      - `defer_loading: optional boolean`

                        If true, tool will not be included in initial system prompt. Only loaded when returned via tool_reference from tool search.

                      - `strict: optional boolean`

                        When true, guarantees schema validation on tool names and inputs

                    - `BetaBrowserToolset20260801 object`

                      The browser toolset: a single `tools[]` entry (carrying no
                      `name`) that declares the browser tool family. The model is served
                      the family's tool with any members disabled via `configs` removed
                      from its schema.

                      - `type: "browser_toolset_20260801"`

                      - `cache_control: optional BetaCacheControlEphemeral or null`

                        Create a cache control breakpoint at this content block.

                      - `configs: optional BetaBrowserToolsetConfigs or null`

                        Sparse per-member overrides, keyed by member name. Absent, null, and {} are equivalent; a member's defaults apply wherever its key is absent.

                        - `type: optional BetaBrowserTypeConfig or null`

                          `type`'s config overrides.

                          - `defer_loading: optional boolean or null`

                            Defer loading for this member. Must resolve to the same value on every enabled member of the toolset.

                          - `enabled: optional boolean or null`

                            Whether this member is offered to the model. Default is per member, per the toolset's documentation. A member whose enabled resolves false is withheld from the served schema.

                        - `close_tab: optional BetaBrowserCloseTabConfig or null`

                          `close_tab`'s config overrides.

                          - `defer_loading: optional boolean or null`

                            Defer loading for this member. Must resolve to the same value on every enabled member of the toolset.

                          - `enabled: optional boolean or null`

                            Whether this member is offered to the model. Default is per member, per the toolset's documentation. A member whose enabled resolves false is withheld from the served schema.

                        - `double_click: optional BetaBrowserDoubleClickConfig or null`

                          `double_click`'s config overrides.

                          - `defer_loading: optional boolean or null`

                            Defer loading for this member. Must resolve to the same value on every enabled member of the toolset.

                          - `enabled: optional boolean or null`

                            Whether this member is offered to the model. Default is per member, per the toolset's documentation. A member whose enabled resolves false is withheld from the served schema.

                        - `file_upload: optional BetaBrowserFileUploadConfig or null`

                          `file_upload`'s config overrides.

                          - `defer_loading: optional boolean or null`

                            Defer loading for this member. Must resolve to the same value on every enabled member of the toolset.

                          - `enabled: optional boolean or null`

                            Whether this member is offered to the model. Default is per member, per the toolset's documentation. A member whose enabled resolves false is withheld from the served schema.

                        - `find: optional BetaBrowserFindConfig or null`

                          `find`'s config overrides.

                          - `defer_loading: optional boolean or null`

                            Defer loading for this member. Must resolve to the same value on every enabled member of the toolset.

                          - `enabled: optional boolean or null`

                            Whether this member is offered to the model. Default is per member, per the toolset's documentation. A member whose enabled resolves false is withheld from the served schema.

                        - `form_input: optional BetaBrowserFormInputConfig or null`

                          `form_input`'s config overrides.

                          - `defer_loading: optional boolean or null`

                            Defer loading for this member. Must resolve to the same value on every enabled member of the toolset.

                          - `enabled: optional boolean or null`

                            Whether this member is offered to the model. Default is per member, per the toolset's documentation. A member whose enabled resolves false is withheld from the served schema.

                        - `get_page_text: optional BetaBrowserGetPageTextConfig or null`

                          `get_page_text`'s config overrides.

                          - `defer_loading: optional boolean or null`

                            Defer loading for this member. Must resolve to the same value on every enabled member of the toolset.

                          - `enabled: optional boolean or null`

                            Whether this member is offered to the model. Default is per member, per the toolset's documentation. A member whose enabled resolves false is withheld from the served schema.

                        - `hold_key: optional BetaBrowserHoldKeyConfig or null`

                          `hold_key`'s config overrides.

                          - `defer_loading: optional boolean or null`

                            Defer loading for this member. Must resolve to the same value on every enabled member of the toolset.

                          - `enabled: optional boolean or null`

                            Whether this member is offered to the model. Default is per member, per the toolset's documentation. A member whose enabled resolves false is withheld from the served schema.

                        - `hover: optional BetaBrowserHoverConfig or null`

                          `hover`'s config overrides.

                          - `defer_loading: optional boolean or null`

                            Defer loading for this member. Must resolve to the same value on every enabled member of the toolset.

                          - `enabled: optional boolean or null`

                            Whether this member is offered to the model. Default is per member, per the toolset's documentation. A member whose enabled resolves false is withheld from the served schema.

                        - `javascript_exec: optional BetaBrowserJavaScriptExecConfig or null`

                          `javascript_exec`'s config overrides.

                          - `defer_loading: optional boolean or null`

                            Defer loading for this member. Must resolve to the same value on every enabled member of the toolset.

                          - `enabled: optional boolean or null`

                            Whether this member is offered to the model. Default is per member, per the toolset's documentation. A member whose enabled resolves false is withheld from the served schema.

                        - `key: optional BetaBrowserKeyConfig or null`

                          `key`'s config overrides.

                          - `defer_loading: optional boolean or null`

                            Defer loading for this member. Must resolve to the same value on every enabled member of the toolset.

                          - `enabled: optional boolean or null`

                            Whether this member is offered to the model. Default is per member, per the toolset's documentation. A member whose enabled resolves false is withheld from the served schema.

                        - `left_click: optional BetaBrowserLeftClickConfig or null`

                          `left_click`'s config overrides.

                          - `defer_loading: optional boolean or null`

                            Defer loading for this member. Must resolve to the same value on every enabled member of the toolset.

                          - `enabled: optional boolean or null`

                            Whether this member is offered to the model. Default is per member, per the toolset's documentation. A member whose enabled resolves false is withheld from the served schema.

                        - `left_click_drag: optional BetaBrowserLeftClickDragConfig or null`

                          `left_click_drag`'s config overrides.

                          - `defer_loading: optional boolean or null`

                            Defer loading for this member. Must resolve to the same value on every enabled member of the toolset.

                          - `enabled: optional boolean or null`

                            Whether this member is offered to the model. Default is per member, per the toolset's documentation. A member whose enabled resolves false is withheld from the served schema.

                        - `left_mouse_down: optional BetaBrowserLeftMouseDownConfig or null`

                          `left_mouse_down`'s config overrides.

                          - `defer_loading: optional boolean or null`

                            Defer loading for this member. Must resolve to the same value on every enabled member of the toolset.

                          - `enabled: optional boolean or null`

                            Whether this member is offered to the model. Default is per member, per the toolset's documentation. A member whose enabled resolves false is withheld from the served schema.

                        - `left_mouse_up: optional BetaBrowserLeftMouseUpConfig or null`

                          `left_mouse_up`'s config overrides.

                          - `defer_loading: optional boolean or null`

                            Defer loading for this member. Must resolve to the same value on every enabled member of the toolset.

                          - `enabled: optional boolean or null`

                            Whether this member is offered to the model. Default is per member, per the toolset's documentation. A member whose enabled resolves false is withheld from the served schema.

                        - `list_tabs: optional BetaBrowserListTabsConfig or null`

                          `list_tabs`'s config overrides.

                          - `defer_loading: optional boolean or null`

                            Defer loading for this member. Must resolve to the same value on every enabled member of the toolset.

                          - `enabled: optional boolean or null`

                            Whether this member is offered to the model. Default is per member, per the toolset's documentation. A member whose enabled resolves false is withheld from the served schema.

                        - `middle_click: optional BetaBrowserMiddleClickConfig or null`

                          `middle_click`'s config overrides.

                          - `defer_loading: optional boolean or null`

                            Defer loading for this member. Must resolve to the same value on every enabled member of the toolset.

                          - `enabled: optional boolean or null`

                            Whether this member is offered to the model. Default is per member, per the toolset's documentation. A member whose enabled resolves false is withheld from the served schema.

                        - `mouse_move: optional BetaBrowserMouseMoveConfig or null`

                          `mouse_move`'s config overrides.

                          - `defer_loading: optional boolean or null`

                            Defer loading for this member. Must resolve to the same value on every enabled member of the toolset.

                          - `enabled: optional boolean or null`

                            Whether this member is offered to the model. Default is per member, per the toolset's documentation. A member whose enabled resolves false is withheld from the served schema.

                        - `navigate: optional BetaBrowserNavigateConfig or null`

                          `navigate`'s config overrides.

                          - `defer_loading: optional boolean or null`

                            Defer loading for this member. Must resolve to the same value on every enabled member of the toolset.

                          - `enabled: optional boolean or null`

                            Whether this member is offered to the model. Default is per member, per the toolset's documentation. A member whose enabled resolves false is withheld from the served schema.

                        - `new_tab: optional BetaBrowserNewTabConfig or null`

                          `new_tab`'s config overrides.

                          - `defer_loading: optional boolean or null`

                            Defer loading for this member. Must resolve to the same value on every enabled member of the toolset.

                          - `enabled: optional boolean or null`

                            Whether this member is offered to the model. Default is per member, per the toolset's documentation. A member whose enabled resolves false is withheld from the served schema.

                        - `read_console: optional BetaBrowserReadConsoleConfig or null`

                          `read_console`'s config overrides.

                          - `defer_loading: optional boolean or null`

                            Defer loading for this member. Must resolve to the same value on every enabled member of the toolset.

                          - `enabled: optional boolean or null`

                            Whether this member is offered to the model. Default is per member, per the toolset's documentation. A member whose enabled resolves false is withheld from the served schema.

                        - `read_network: optional BetaBrowserReadNetworkConfig or null`

                          `read_network`'s config overrides.

                          - `defer_loading: optional boolean or null`

                            Defer loading for this member. Must resolve to the same value on every enabled member of the toolset.

                          - `enabled: optional boolean or null`

                            Whether this member is offered to the model. Default is per member, per the toolset's documentation. A member whose enabled resolves false is withheld from the served schema.

                        - `read_page: optional BetaBrowserReadPageConfig or null`

                          `read_page`'s config overrides.

                          - `defer_loading: optional boolean or null`

                            Defer loading for this member. Must resolve to the same value on every enabled member of the toolset.

                          - `enabled: optional boolean or null`

                            Whether this member is offered to the model. Default is per member, per the toolset's documentation. A member whose enabled resolves false is withheld from the served schema.

                        - `right_click: optional BetaBrowserRightClickConfig or null`

                          `right_click`'s config overrides.

                          - `defer_loading: optional boolean or null`

                            Defer loading for this member. Must resolve to the same value on every enabled member of the toolset.

                          - `enabled: optional boolean or null`

                            Whether this member is offered to the model. Default is per member, per the toolset's documentation. A member whose enabled resolves false is withheld from the served schema.

                        - `screenshot: optional BetaBrowserScreenshotConfig or null`

                          `screenshot`'s config overrides.

                          - `defer_loading: optional boolean or null`

                            Defer loading for this member. Must resolve to the same value on every enabled member of the toolset.

                          - `enabled: optional boolean or null`

                            Whether this member is offered to the model. Default is per member, per the toolset's documentation. A member whose enabled resolves false is withheld from the served schema.

                        - `scroll: optional BetaBrowserScrollConfig or null`

                          `scroll`'s config overrides.

                          - `defer_loading: optional boolean or null`

                            Defer loading for this member. Must resolve to the same value on every enabled member of the toolset.

                          - `enabled: optional boolean or null`

                            Whether this member is offered to the model. Default is per member, per the toolset's documentation. A member whose enabled resolves false is withheld from the served schema.

                        - `scroll_to: optional BetaBrowserScrollToConfig or null`

                          `scroll_to`'s config overrides.

                          - `defer_loading: optional boolean or null`

                            Defer loading for this member. Must resolve to the same value on every enabled member of the toolset.

                          - `enabled: optional boolean or null`

                            Whether this member is offered to the model. Default is per member, per the toolset's documentation. A member whose enabled resolves false is withheld from the served schema.

                        - `switch_tab: optional BetaBrowserSwitchTabConfig or null`

                          `switch_tab`'s config overrides.

                          - `defer_loading: optional boolean or null`

                            Defer loading for this member. Must resolve to the same value on every enabled member of the toolset.

                          - `enabled: optional boolean or null`

                            Whether this member is offered to the model. Default is per member, per the toolset's documentation. A member whose enabled resolves false is withheld from the served schema.

                        - `triple_click: optional BetaBrowserTripleClickConfig or null`

                          `triple_click`'s config overrides.

                          - `defer_loading: optional boolean or null`

                            Defer loading for this member. Must resolve to the same value on every enabled member of the toolset.

                          - `enabled: optional boolean or null`

                            Whether this member is offered to the model. Default is per member, per the toolset's documentation. A member whose enabled resolves false is withheld from the served schema.

                        - `wait: optional BetaBrowserWaitConfig or null`

                          `wait`'s config overrides.

                          - `defer_loading: optional boolean or null`

                            Defer loading for this member. Must resolve to the same value on every enabled member of the toolset.

                          - `enabled: optional boolean or null`

                            Whether this member is offered to the model. Default is per member, per the toolset's documentation. A member whose enabled resolves false is withheld from the served schema.

                        - `zoom: optional BetaBrowserZoomConfig or null`

                          `zoom`'s config overrides.

                          - `defer_loading: optional boolean or null`

                            Defer loading for this member. Must resolve to the same value on every enabled member of the toolset.

                          - `enabled: optional boolean or null`

                            Whether this member is offered to the model. Default is per member, per the toolset's documentation. A member whose enabled resolves false is withheld from the served schema.

                    - `BetaToolComputerUse20241022 object`

                      - `type: "computer_20241022"`

                      - `display_height_px: number`

                        The height of the display in pixels.

                        minimum: 1

                      - `display_width_px: number`

                        The width of the display in pixels.

                        minimum: 1

                      - `name: "computer"`

                        Name of the tool.

                        This is how the tool will be called by the model and in `tool_use` blocks.

                      - `allowed_callers: optional array of "direct" or "code_execution_20250825" or "code_execution_20260120" or "code_execution_20260521"`

                        - `"direct"`

                        - `"code_execution_20250825"`

                        - `"code_execution_20260120"`

                        - `"code_execution_20260521"`

                      - `cache_control: optional BetaCacheControlEphemeral or null`

                        Create a cache control breakpoint at this content block.

                      - `defer_loading: optional boolean`

                        If true, tool will not be included in initial system prompt. Only loaded when returned via tool_reference from tool search.

                      - `display_number: optional number or null`

                        The X11 display number (e.g. 0, 1) for the display.

                        minimum: 0

                      - `input_examples: optional array of map[unknown]`

                      - `strict: optional boolean`

                        When true, guarantees schema validation on tool names and inputs

                    - `BetaMemoryTool20250818 object`

                      - `type: "memory_20250818"`

                      - `name: "memory"`

                        Name of the tool.

                        This is how the tool will be called by the model and in `tool_use` blocks.

                      - `allowed_callers: optional array of "direct" or "code_execution_20250825" or "code_execution_20260120" or "code_execution_20260521"`

                        - `"direct"`

                        - `"code_execution_20250825"`

                        - `"code_execution_20260120"`

                        - `"code_execution_20260521"`

                      - `cache_control: optional BetaCacheControlEphemeral or null`

                        Create a cache control breakpoint at this content block.

                      - `defer_loading: optional boolean`

                        If true, tool will not be included in initial system prompt. Only loaded when returned via tool_reference from tool search.

                      - `input_examples: optional array of map[unknown]`

                      - `strict: optional boolean`

                        When true, guarantees schema validation on tool names and inputs

                    - `BetaToolComputerUse20250124 object`

                      - `type: "computer_20250124"`

                      - `display_height_px: number`

                        The height of the display in pixels.

                        minimum: 1

                      - `display_width_px: number`

                        The width of the display in pixels.

                        minimum: 1

                      - `name: "computer"`

                        Name of the tool.

                        This is how the tool will be called by the model and in `tool_use` blocks.

                      - `allowed_callers: optional array of "direct" or "code_execution_20250825" or "code_execution_20260120" or "code_execution_20260521"`

                        - `"direct"`

                        - `"code_execution_20250825"`

                        - `"code_execution_20260120"`

                        - `"code_execution_20260521"`

                      - `cache_control: optional BetaCacheControlEphemeral or null`

                        Create a cache control breakpoint at this content block.

                      - `defer_loading: optional boolean`

                        If true, tool will not be included in initial system prompt. Only loaded when returned via tool_reference from tool search.

                      - `display_number: optional number or null`

                        The X11 display number (e.g. 0, 1) for the display.

                        minimum: 0

                      - `input_examples: optional array of map[unknown]`

                      - `strict: optional boolean`

                        When true, guarantees schema validation on tool names and inputs

                    - `BetaToolTextEditor20241022 object`

                      - `type: "text_editor_20241022"`

                      - `name: "str_replace_editor"`

                        Name of the tool.

                        This is how the tool will be called by the model and in `tool_use` blocks.

                      - `allowed_callers: optional array of "direct" or "code_execution_20250825" or "code_execution_20260120" or "code_execution_20260521"`

                        - `"direct"`

                        - `"code_execution_20250825"`

                        - `"code_execution_20260120"`

                        - `"code_execution_20260521"`

                      - `cache_control: optional BetaCacheControlEphemeral or null`

                        Create a cache control breakpoint at this content block.

                      - `defer_loading: optional boolean`

                        If true, tool will not be included in initial system prompt. Only loaded when returned via tool_reference from tool search.

                      - `input_examples: optional array of map[unknown]`

                      - `strict: optional boolean`

                        When true, guarantees schema validation on tool names and inputs

                    - `BetaToolComputerUse20251124 object`

                      - `type: "computer_20251124"`

                      - `display_height_px: number`

                        The height of the display in pixels.

                        minimum: 1

                      - `display_width_px: number`

                        The width of the display in pixels.

                        minimum: 1

                      - `name: "computer"`

                        Name of the tool.

                        This is how the tool will be called by the model and in `tool_use` blocks.

                      - `allowed_callers: optional array of "direct" or "code_execution_20250825" or "code_execution_20260120" or "code_execution_20260521"`

                        - `"direct"`

                        - `"code_execution_20250825"`

                        - `"code_execution_20260120"`

                        - `"code_execution_20260521"`

                      - `cache_control: optional BetaCacheControlEphemeral or null`

                        Create a cache control breakpoint at this content block.

                      - `defer_loading: optional boolean`

                        If true, tool will not be included in initial system prompt. Only loaded when returned via tool_reference from tool search.

                      - `display_number: optional number or null`

                        The X11 display number (e.g. 0, 1) for the display.

                        minimum: 0

                      - `enable_zoom: optional boolean`

                        Whether to enable an action to take a zoomed-in screenshot of the screen.

                      - `input_examples: optional array of map[unknown]`

                      - `strict: optional boolean`

                        When true, guarantees schema validation on tool names and inputs

                    - `BetaComputerToolset20260801 object`

                      The computer toolset: a single `tools[]` entry (carrying no
                      `name`) that declares the computer tool family. The model is
                      served the family's tool with any members disabled via `configs`
                      removed from its schema. Every member is enabled by default, zoom
                      included. The single-tool options `display_number` and
                      `enable_zoom` are not fields of a toolset entry — it carries only
                      `type`, `configs`, and `cache_control`; zoom is controlled
                      via `configs.zoom.enabled`.

                      - `type: "computer_toolset_20260801"`

                      - `cache_control: optional BetaCacheControlEphemeral or null`

                        Create a cache control breakpoint at this content block.

                      - `configs: optional BetaComputerToolsetConfigs or null`

                        Sparse per-member overrides, keyed by member name. Absent, null, and {} are equivalent; a member's defaults apply wherever its key is absent.

                        - `type: optional BetaComputerTypeConfig or null`

                          `type`'s config overrides.

                          - `defer_loading: optional boolean or null`

                            Defer loading for this member. Must resolve to the same value on every enabled member of the toolset.

                          - `enabled: optional boolean or null`

                            Whether this member is offered to the model. Default is per member, per the toolset's documentation. A member whose enabled resolves false is withheld from the served schema.

                        - `cursor_position: optional BetaComputerCursorPositionConfig or null`

                          `cursor_position`'s config overrides.

                          - `defer_loading: optional boolean or null`

                            Defer loading for this member. Must resolve to the same value on every enabled member of the toolset.

                          - `enabled: optional boolean or null`

                            Whether this member is offered to the model. Default is per member, per the toolset's documentation. A member whose enabled resolves false is withheld from the served schema.

                        - `double_click: optional BetaComputerDoubleClickConfig or null`

                          `double_click`'s config overrides.

                          - `defer_loading: optional boolean or null`

                            Defer loading for this member. Must resolve to the same value on every enabled member of the toolset.

                          - `enabled: optional boolean or null`

                            Whether this member is offered to the model. Default is per member, per the toolset's documentation. A member whose enabled resolves false is withheld from the served schema.

                        - `hold_key: optional BetaComputerHoldKeyConfig or null`

                          `hold_key`'s config overrides.

                          - `defer_loading: optional boolean or null`

                            Defer loading for this member. Must resolve to the same value on every enabled member of the toolset.

                          - `enabled: optional boolean or null`

                            Whether this member is offered to the model. Default is per member, per the toolset's documentation. A member whose enabled resolves false is withheld from the served schema.

                        - `key: optional BetaComputerKeyConfig or null`

                          `key`'s config overrides.

                          - `defer_loading: optional boolean or null`

                            Defer loading for this member. Must resolve to the same value on every enabled member of the toolset.

                          - `enabled: optional boolean or null`

                            Whether this member is offered to the model. Default is per member, per the toolset's documentation. A member whose enabled resolves false is withheld from the served schema.

                        - `left_click: optional BetaComputerLeftClickConfig or null`

                          `left_click`'s config overrides.

                          - `defer_loading: optional boolean or null`

                            Defer loading for this member. Must resolve to the same value on every enabled member of the toolset.

                          - `enabled: optional boolean or null`

                            Whether this member is offered to the model. Default is per member, per the toolset's documentation. A member whose enabled resolves false is withheld from the served schema.

                        - `left_click_drag: optional BetaComputerLeftClickDragConfig or null`

                          `left_click_drag`'s config overrides.

                          - `defer_loading: optional boolean or null`

                            Defer loading for this member. Must resolve to the same value on every enabled member of the toolset.

                          - `enabled: optional boolean or null`

                            Whether this member is offered to the model. Default is per member, per the toolset's documentation. A member whose enabled resolves false is withheld from the served schema.

                        - `left_mouse_down: optional BetaComputerLeftMouseDownConfig or null`

                          `left_mouse_down`'s config overrides.

                          - `defer_loading: optional boolean or null`

                            Defer loading for this member. Must resolve to the same value on every enabled member of the toolset.

                          - `enabled: optional boolean or null`

                            Whether this member is offered to the model. Default is per member, per the toolset's documentation. A member whose enabled resolves false is withheld from the served schema.

                        - `left_mouse_up: optional BetaComputerLeftMouseUpConfig or null`

                          `left_mouse_up`'s config overrides.

                          - `defer_loading: optional boolean or null`

                            Defer loading for this member. Must resolve to the same value on every enabled member of the toolset.

                          - `enabled: optional boolean or null`

                            Whether this member is offered to the model. Default is per member, per the toolset's documentation. A member whose enabled resolves false is withheld from the served schema.

                        - `middle_click: optional BetaComputerMiddleClickConfig or null`

                          `middle_click`'s config overrides.

                          - `defer_loading: optional boolean or null`

                            Defer loading for this member. Must resolve to the same value on every enabled member of the toolset.

                          - `enabled: optional boolean or null`

                            Whether this member is offered to the model. Default is per member, per the toolset's documentation. A member whose enabled resolves false is withheld from the served schema.

                        - `mouse_move: optional BetaComputerMouseMoveConfig or null`

                          `mouse_move`'s config overrides.

                          - `defer_loading: optional boolean or null`

                            Defer loading for this member. Must resolve to the same value on every enabled member of the toolset.

                          - `enabled: optional boolean or null`

                            Whether this member is offered to the model. Default is per member, per the toolset's documentation. A member whose enabled resolves false is withheld from the served schema.

                        - `right_click: optional BetaComputerRightClickConfig or null`

                          `right_click`'s config overrides.

                          - `defer_loading: optional boolean or null`

                            Defer loading for this member. Must resolve to the same value on every enabled member of the toolset.

                          - `enabled: optional boolean or null`

                            Whether this member is offered to the model. Default is per member, per the toolset's documentation. A member whose enabled resolves false is withheld from the served schema.

                        - `screenshot: optional BetaComputerScreenshotConfig or null`

                          `screenshot`'s config overrides.

                          - `defer_loading: optional boolean or null`

                            Defer loading for this member. Must resolve to the same value on every enabled member of the toolset.

                          - `enabled: optional boolean or null`

                            Whether this member is offered to the model. Default is per member, per the toolset's documentation. A member whose enabled resolves false is withheld from the served schema.

                        - `scroll: optional BetaComputerScrollConfig or null`

                          `scroll`'s config overrides.

                          - `defer_loading: optional boolean or null`

                            Defer loading for this member. Must resolve to the same value on every enabled member of the toolset.

                          - `enabled: optional boolean or null`

                            Whether this member is offered to the model. Default is per member, per the toolset's documentation. A member whose enabled resolves false is withheld from the served schema.

                        - `triple_click: optional BetaComputerTripleClickConfig or null`

                          `triple_click`'s config overrides.

                          - `defer_loading: optional boolean or null`

                            Defer loading for this member. Must resolve to the same value on every enabled member of the toolset.

                          - `enabled: optional boolean or null`

                            Whether this member is offered to the model. Default is per member, per the toolset's documentation. A member whose enabled resolves false is withheld from the served schema.

                        - `wait: optional BetaComputerWaitConfig or null`

                          `wait`'s config overrides.

                          - `defer_loading: optional boolean or null`

                            Defer loading for this member. Must resolve to the same value on every enabled member of the toolset.

                          - `enabled: optional boolean or null`

                            Whether this member is offered to the model. Default is per member, per the toolset's documentation. A member whose enabled resolves false is withheld from the served schema.

                        - `zoom: optional BetaComputerZoomConfig or null`

                          `zoom`'s config overrides.

                          - `defer_loading: optional boolean or null`

                            Defer loading for this member. Must resolve to the same value on every enabled member of the toolset.

                          - `enabled: optional boolean or null`

                            Whether this member is offered to the model. Default is per member, per the toolset's documentation. A member whose enabled resolves false is withheld from the served schema.

                    - `BetaToolTextEditor20250124 object`

                      - `type: "text_editor_20250124"`

                      - `name: "str_replace_editor"`

                        Name of the tool.

                        This is how the tool will be called by the model and in `tool_use` blocks.

                      - `allowed_callers: optional array of "direct" or "code_execution_20250825" or "code_execution_20260120" or "code_execution_20260521"`

                        - `"direct"`

                        - `"code_execution_20250825"`

                        - `"code_execution_20260120"`

                        - `"code_execution_20260521"`

                      - `cache_control: optional BetaCacheControlEphemeral or null`

                        Create a cache control breakpoint at this content block.

                      - `defer_loading: optional boolean`

                        If true, tool will not be included in initial system prompt. Only loaded when returned via tool_reference from tool search.

                      - `input_examples: optional array of map[unknown]`

                      - `strict: optional boolean`

                        When true, guarantees schema validation on tool names and inputs

                    - `BetaToolTextEditor20250429 object`

                      - `type: "text_editor_20250429"`

                      - `name: "str_replace_based_edit_tool"`

                        Name of the tool.

                        This is how the tool will be called by the model and in `tool_use` blocks.

                      - `allowed_callers: optional array of "direct" or "code_execution_20250825" or "code_execution_20260120" or "code_execution_20260521"`

                        - `"direct"`

                        - `"code_execution_20250825"`

                        - `"code_execution_20260120"`

                        - `"code_execution_20260521"`

                      - `cache_control: optional BetaCacheControlEphemeral or null`

                        Create a cache control breakpoint at this content block.

                      - `defer_loading: optional boolean`

                        If true, tool will not be included in initial system prompt. Only loaded when returned via tool_reference from tool search.

                      - `input_examples: optional array of map[unknown]`

                      - `strict: optional boolean`

                        When true, guarantees schema validation on tool names and inputs

                    - `BetaToolTextEditor20250728 object`

                      - `type: "text_editor_20250728"`

                      - `name: "str_replace_based_edit_tool"`

                        Name of the tool.

                        This is how the tool will be called by the model and in `tool_use` blocks.

                      - `allowed_callers: optional array of "direct" or "code_execution_20250825" or "code_execution_20260120" or "code_execution_20260521"`

                        - `"direct"`

                        - `"code_execution_20250825"`

                        - `"code_execution_20260120"`

                        - `"code_execution_20260521"`

                      - `cache_control: optional BetaCacheControlEphemeral or null`

                        Create a cache control breakpoint at this content block.

                      - `defer_loading: optional boolean`

                        If true, tool will not be included in initial system prompt. Only loaded when returned via tool_reference from tool search.

                      - `input_examples: optional array of map[unknown]`

                      - `max_characters: optional number or null`

                        Maximum number of characters to display when viewing a file. If not specified, defaults to displaying the full file.

                        minimum: 1

                      - `strict: optional boolean`

                        When true, guarantees schema validation on tool names and inputs

                    - `BetaWebSearchTool20250305 object`

                      - `type: "web_search_20250305"`

                      - `name: "web_search"`

                        Name of the tool.

                        This is how the tool will be called by the model and in `tool_use` blocks.

                      - `allowed_callers: optional array of "direct" or "code_execution_20250825" or "code_execution_20260120" or "code_execution_20260521"`

                        - `"direct"`

                        - `"code_execution_20250825"`

                        - `"code_execution_20260120"`

                        - `"code_execution_20260521"`

                      - `allowed_domains: optional array of string or null`

                        If provided, only these domains will be included in results. Cannot be used alongside `blocked_domains`.

                      - `blocked_domains: optional array of string or null`

                        If provided, these domains will never appear in results. Cannot be used alongside `allowed_domains`.

                      - `cache_control: optional BetaCacheControlEphemeral or null`

                        Create a cache control breakpoint at this content block.

                      - `defer_loading: optional boolean`

                        If true, tool will not be included in initial system prompt. Only loaded when returned via tool_reference from tool search.

                      - `max_uses: optional number or null`

                        Maximum number of times the tool can be used in the API request.

                        minimum: 1

                      - `strict: optional boolean`

                        When true, guarantees schema validation on tool names and inputs

                      - `user_location: optional BetaUserLocation or null`

                        Parameters for the user's location. Used to provide more relevant search results.

                        - `type: "approximate"`

                        - `city: optional string or null`

                          The city of the user.

                          minLength: 1, maxLength: 255

                        - `country: optional string or null`

                          The two letter [ISO country code](https://en.wikipedia.org/wiki/ISO_3166-1_alpha-2) of the user.

                          minLength: 2, maxLength: 2

                        - `region: optional string or null`

                          The region of the user.

                          minLength: 1, maxLength: 255

                        - `timezone: optional string or null`

                          The [IANA timezone](https://nodatime.org/TimeZones) of the user.

                          minLength: 1, maxLength: 255

                    - `BetaWebFetchTool20250910 object`

                      - `type: "web_fetch_20250910"`

                      - `name: "web_fetch"`

                        Name of the tool.

                        This is how the tool will be called by the model and in `tool_use` blocks.

                      - `allowed_callers: optional array of "direct" or "code_execution_20250825" or "code_execution_20260120" or "code_execution_20260521"`

                        - `"direct"`

                        - `"code_execution_20250825"`

                        - `"code_execution_20260120"`

                        - `"code_execution_20260521"`

                      - `allowed_domains: optional array of string or null`

                        List of domains to allow fetching from

                      - `blocked_domains: optional array of string or null`

                        List of domains to block fetching from

                      - `cache_control: optional BetaCacheControlEphemeral or null`

                        Create a cache control breakpoint at this content block.

                      - `citations: optional BetaCitationsConfigParam or null`

                        Citations configuration for fetched documents. Citations are disabled by default.

                      - `defer_loading: optional boolean`

                        If true, tool will not be included in initial system prompt. Only loaded when returned via tool_reference from tool search.

                      - `max_content_tokens: optional number or null`

                        Maximum number of tokens used by including web page text content in the context. The limit is approximate and does not apply to binary content such as PDFs.

                        minimum: 1

                      - `max_uses: optional number or null`

                        Maximum number of times the tool can be used in the API request.

                        minimum: 1

                      - `strict: optional boolean`

                        When true, guarantees schema validation on tool names and inputs

                      - `url_sources: optional BetaWebFetchURLSources or null`

                        Which sources contribute to the set of URLs the tool may fetch. Omitted means every source.

                        - `client_tool_results: optional BetaWebFetchURLSourceAll or BetaWebFetchURLSourceNone or BetaWebFetchURLSourceOnly or BetaWebFetchURLSourceExcept`

                          Which client tools' results contribute fetchable URLs: "all", "none", or an only or except list of client tool names from tools[].

                          - `BetaWebFetchURLSourceAll object`

                            The `url_sources` variant under which a source contributes in
                            full: every result of the tool filter's source, or all user input.

                            - `type: "all"`

                          - `BetaWebFetchURLSourceNone object`

                            The `url_sources` variant under which a source contributes nothing:
                            no result of the tool filter's source, or no user input.

                            - `type: "none"`

                          - `BetaWebFetchURLSourceOnly object`

                            The tool filter variant under which only the named tools' results
                            contribute.

                            - `type: "only"`

                            - `tools: array of BetaWebFetchURLSourceToolReference`

                              - `type: "tool_reference"`

                              - `name: string`

                          - `BetaWebFetchURLSourceExcept object`

                            The tool filter variant under which every result but the named
                            tools' contributes.

                            - `type: "except"`

                            - `tools: array of BetaWebFetchURLSourceToolReference`

                              - `type: "tool_reference"`

                              - `name: string`

                        - `server_tool_results: optional BetaWebFetchURLSourceAll or BetaWebFetchURLSourceNone or BetaWebFetchURLSourceOnly or BetaWebFetchURLSourceExcept`

                          Which server tools' results contribute fetchable URLs: "all", "none", or an only or except list of server tool names from tools[]; only web_search and web_fetch results ever contribute.

                          - `BetaWebFetchURLSourceAll object`

                            The `url_sources` variant under which a source contributes in
                            full: every result of the tool filter's source, or all user input.

                          - `BetaWebFetchURLSourceNone object`

                            The `url_sources` variant under which a source contributes nothing:
                            no result of the tool filter's source, or no user input.

                          - `BetaWebFetchURLSourceOnly object`

                            The tool filter variant under which only the named tools' results
                            contribute.

                          - `BetaWebFetchURLSourceExcept object`

                            The tool filter variant under which every result but the named
                            tools' contributes.

                        - `user_input: optional BetaWebFetchURLSourceAll or BetaWebFetchURLSourceNone`

                          Whether URLs in user messages are fetchable: "all" or "none".

                          - `BetaWebFetchURLSourceAll object`

                            The `url_sources` variant under which a source contributes in
                            full: every result of the tool filter's source, or all user input.

                          - `BetaWebFetchURLSourceNone object`

                            The `url_sources` variant under which a source contributes nothing:
                            no result of the tool filter's source, or no user input.

                    - `BetaWebSearchTool20260209 object`

                      - `type: "web_search_20260209"`

                      - `name: "web_search"`

                        Name of the tool.

                        This is how the tool will be called by the model and in `tool_use` blocks.

                      - `allowed_callers: optional array of "direct" or "code_execution_20250825" or "code_execution_20260120" or "code_execution_20260521"`

                        - `"direct"`

                        - `"code_execution_20250825"`

                        - `"code_execution_20260120"`

                        - `"code_execution_20260521"`

                      - `allowed_domains: optional array of string or null`

                        If provided, only these domains will be included in results. Cannot be used alongside `blocked_domains`.

                      - `blocked_domains: optional array of string or null`

                        If provided, these domains will never appear in results. Cannot be used alongside `allowed_domains`.

                      - `cache_control: optional BetaCacheControlEphemeral or null`

                        Create a cache control breakpoint at this content block.

                      - `defer_loading: optional boolean`

                        If true, tool will not be included in initial system prompt. Only loaded when returned via tool_reference from tool search.

                      - `max_uses: optional number or null`

                        Maximum number of times the tool can be used in the API request.

                        minimum: 1

                      - `strict: optional boolean`

                        When true, guarantees schema validation on tool names and inputs

                      - `user_location: optional BetaUserLocation or null`

                        Parameters for the user's location. Used to provide more relevant search results.

                    - `BetaWebFetchTool20260209 object`

                      - `type: "web_fetch_20260209"`

                      - `name: "web_fetch"`

                        Name of the tool.

                        This is how the tool will be called by the model and in `tool_use` blocks.

                      - `allowed_callers: optional array of "direct" or "code_execution_20250825" or "code_execution_20260120" or "code_execution_20260521"`

                        - `"direct"`

                        - `"code_execution_20250825"`

                        - `"code_execution_20260120"`

                        - `"code_execution_20260521"`

                      - `allowed_domains: optional array of string or null`

                        List of domains to allow fetching from

                      - `blocked_domains: optional array of string or null`

                        List of domains to block fetching from

                      - `cache_control: optional BetaCacheControlEphemeral or null`

                        Create a cache control breakpoint at this content block.

                      - `citations: optional BetaCitationsConfigParam or null`

                        Citations configuration for fetched documents. Citations are disabled by default.

                      - `defer_loading: optional boolean`

                        If true, tool will not be included in initial system prompt. Only loaded when returned via tool_reference from tool search.

                      - `max_content_tokens: optional number or null`

                        Maximum number of tokens used by including web page text content in the context. The limit is approximate and does not apply to binary content such as PDFs.

                        minimum: 1

                      - `max_uses: optional number or null`

                        Maximum number of times the tool can be used in the API request.

                        minimum: 1

                      - `strict: optional boolean`

                        When true, guarantees schema validation on tool names and inputs

                      - `url_sources: optional BetaWebFetchURLSources or null`

                        Which sources contribute to the set of URLs the tool may fetch. Omitted means every source.

                    - `BetaWebFetchTool20260309 object`

                      Web fetch tool with use_cache parameter for bypassing cached content.

                      - `type: "web_fetch_20260309"`

                      - `name: "web_fetch"`

                        Name of the tool.

                        This is how the tool will be called by the model and in `tool_use` blocks.

                      - `allowed_callers: optional array of "direct" or "code_execution_20250825" or "code_execution_20260120" or "code_execution_20260521"`

                        - `"direct"`

                        - `"code_execution_20250825"`

                        - `"code_execution_20260120"`

                        - `"code_execution_20260521"`

                      - `allowed_domains: optional array of string or null`

                        List of domains to allow fetching from

                      - `blocked_domains: optional array of string or null`

                        List of domains to block fetching from

                      - `cache_control: optional BetaCacheControlEphemeral or null`

                        Create a cache control breakpoint at this content block.

                      - `citations: optional BetaCitationsConfigParam or null`

                        Citations configuration for fetched documents. Citations are disabled by default.

                      - `defer_loading: optional boolean`

                        If true, tool will not be included in initial system prompt. Only loaded when returned via tool_reference from tool search.

                      - `max_content_tokens: optional number or null`

                        Maximum number of tokens used by including web page text content in the context. The limit is approximate and does not apply to binary content such as PDFs.

                        minimum: 1

                      - `max_uses: optional number or null`

                        Maximum number of times the tool can be used in the API request.

                        minimum: 1

                      - `strict: optional boolean`

                        When true, guarantees schema validation on tool names and inputs

                      - `url_sources: optional BetaWebFetchURLSources or null`

                        Which sources contribute to the set of URLs the tool may fetch. Omitted means every source.

                      - `use_cache: optional boolean`

                        Whether to use cached content. Set to false to bypass the cache and fetch fresh content. Only set to false when the user explicitly requests fresh content or when fetching rapidly-changing sources.

                    - `BetaWebSearchTool20260318 object`

                      - `type: "web_search_20260318"`

                      - `name: "web_search"`

                        Name of the tool.

                        This is how the tool will be called by the model and in `tool_use` blocks.

                      - `allowed_callers: optional array of "direct" or "code_execution_20250825" or "code_execution_20260120" or "code_execution_20260521"`

                        - `"direct"`

                        - `"code_execution_20250825"`

                        - `"code_execution_20260120"`

                        - `"code_execution_20260521"`

                      - `allowed_domains: optional array of string or null`

                        If provided, only these domains will be included in results. Cannot be used alongside `blocked_domains`.

                      - `blocked_domains: optional array of string or null`

                        If provided, these domains will never appear in results. Cannot be used alongside `allowed_domains`.

                      - `cache_control: optional BetaCacheControlEphemeral or null`

                        Create a cache control breakpoint at this content block.

                      - `defer_loading: optional boolean`

                        If true, tool will not be included in initial system prompt. Only loaded when returned via tool_reference from tool search.

                      - `max_uses: optional number or null`

                        Maximum number of times the tool can be used in the API request.

                        minimum: 1

                      - `response_inclusion: optional "full" or "excluded"`

                        How this tool's result blocks appear in the API response when the result was consumed by a completed code_execution call in the same turn. 'full' returns the complete content (default). 'excluded' drops the nested server_tool_use and result block pair entirely. Results from direct calls, or from code_execution calls that paused before completing, are always returned in full so they can be sent back on the next turn.

                        - `"full"`

                        - `"excluded"`

                      - `strict: optional boolean`

                        When true, guarantees schema validation on tool names and inputs

                      - `user_location: optional BetaUserLocation or null`

                        Parameters for the user's location. Used to provide more relevant search results.

                    - `BetaWebFetchTool20260318 object`

                      - `type: "web_fetch_20260318"`

                      - `name: "web_fetch"`

                        Name of the tool.

                        This is how the tool will be called by the model and in `tool_use` blocks.

                      - `allowed_callers: optional array of "direct" or "code_execution_20250825" or "code_execution_20260120" or "code_execution_20260521"`

                        - `"direct"`

                        - `"code_execution_20250825"`

                        - `"code_execution_20260120"`

                        - `"code_execution_20260521"`

                      - `allowed_domains: optional array of string or null`

                        List of domains to allow fetching from

                      - `blocked_domains: optional array of string or null`

                        List of domains to block fetching from

                      - `cache_control: optional BetaCacheControlEphemeral or null`

                        Create a cache control breakpoint at this content block.

                      - `citations: optional BetaCitationsConfigParam or null`

                        Citations configuration for fetched documents. Citations are disabled by default.

                      - `defer_loading: optional boolean`

                        If true, tool will not be included in initial system prompt. Only loaded when returned via tool_reference from tool search.

                      - `max_content_tokens: optional number or null`

                        Maximum number of tokens used by including web page text content in the context. The limit is approximate and does not apply to binary content such as PDFs.

                        minimum: 1

                      - `max_uses: optional number or null`

                        Maximum number of times the tool can be used in the API request.

                        minimum: 1

                      - `response_inclusion: optional "full" or "excluded"`

                        How this tool's result blocks appear in the API response when the result was consumed by a completed code_execution call in the same turn. 'full' returns the complete content (default). 'excluded' drops the nested server_tool_use and result block pair entirely. Results from direct calls, or from code_execution calls that paused before completing, are always returned in full so they can be sent back on the next turn.

                        - `"full"`

                        - `"excluded"`

                      - `strict: optional boolean`

                        When true, guarantees schema validation on tool names and inputs

                      - `url_sources: optional BetaWebFetchURLSources or null`

                        Which sources contribute to the set of URLs the tool may fetch. Omitted means every source.

                      - `use_cache: optional boolean`

                        Whether to use cached content. Set to false to bypass the cache and fetch fresh content. Only set to false when the user explicitly requests fresh content or when fetching rapidly-changing sources.

                    - `BetaAdvisorTool20260301 object`

                      - `type: "advisor_20260301"`

                      - `model: Model`

                        The model that will complete your prompt.

                        See [models](https://docs.anthropic.com/en/docs/models-overview) for additional details and options.

                        - `"claude-opus-5-6"`

                          Powerful intelligence for coding, knowledge work, and long-running agents

                        - `"claude-sonnet-5-6"`

                          Efficient model for coding and agents

                        - `"claude-fable-5-2"`

                          Built for the most ambitious work in coding, enterprise workflows, and the sciences

                        - `"claude-mythos-5-2"`

                          Built for the most demanding cybersecurity and life sciences research, available through verification programs

                        - `"claude-haiku-5-5"`

                          Fastest model for high-volume, real-time tasks

                        - `"claude-sonnet-5-5"`

                          Efficient model for coding and agents

                        - `"claude-fable-5-1"`

                          Frontier intelligence for ambitious tasks across coding, scientific discovery, and enterprise workflows

                        - `"claude-opus-5-5"`

                          Powerful intelligence for coding, knowledge work, and long-running agents

                        - `"claude-mythos-5-1"`

                          Our most capable model for cybersecurity and biology research, available through trusted access programs

                        - `"claude-sonnet-5"`

                          Efficient model for coding and agents

                        - `"claude-fable-5"`

                          Next generation of intelligence for the hardest knowledge work and coding problems

                        - `"claude-mythos-5"`

                          Most capable model for cybersecurity and biology research

                        - `"claude-opus-5"`

                          Powerful intelligence for long-running agents and coding

                        - `"claude-opus-4-8"`

                          Powerful intelligence for long-running agents and coding

                        - `"claude-opus-4-7"`

                          Powerful intelligence for long-running agents and coding

                        - `"claude-opus-4-6"`

                          Powerful intelligence for long-running agents and coding

                        - `"claude-sonnet-4-6"`

                          Best combination of speed and intelligence

                        - `"claude-haiku-4-5"`

                        - `"claude-haiku-4-5-20251001"`

                        - `"claude-opus-4-5"`

                          **Deprecated**: Will reach end-of-life on January 22, 2027. Please migrate to claude-opus-5-5. Visit https://docs.anthropic.com/en/docs/resources/model-deprecations for more information.

                          Powerful intelligence for long-running agents and coding

                        - `"claude-opus-4-5-20251101"`

                          **Deprecated**: Will reach end-of-life on January 22, 2027. Please migrate to claude-opus-5-5. Visit https://docs.anthropic.com/en/docs/resources/model-deprecations for more information.

                          Powerful intelligence for long-running agents and coding

                        - `string`

                      - `name: "advisor"`

                        Name of the tool.

                        This is how the tool will be called by the model and in `tool_use` blocks.

                      - `allowed_callers: optional array of "direct" or "code_execution_20250825" or "code_execution_20260120" or "code_execution_20260521"`

                        - `"direct"`

                        - `"code_execution_20250825"`

                        - `"code_execution_20260120"`

                        - `"code_execution_20260521"`

                      - `cache_control: optional BetaCacheControlEphemeral or null`

                        Create a cache control breakpoint at this content block.

                      - `caching: optional BetaCacheControlEphemeral or null`

                        Caching for the advisor's own prompt. When set, each advisor call writes a cache entry at the given TTL so subsequent calls in the same conversation read the stable prefix. When omitted, the advisor prompt is not cached.

                      - `defer_loading: optional boolean`

                        If true, tool will not be included in initial system prompt. Only loaded when returned via tool_reference from tool search.

                      - `max_tokens: optional number or null`

                        Bounds the advisor's total output (thinking + text) per call. When the advisor hits this cap, the returned advisor_result or advisor_redacted_result block carries stop_reason='max_tokens', and a truncation note is appended to the advice text the worker model sees (inside the encrypted blob in redacted mode). When set, the API also passes the advisor its remaining-token budget, so the advisor shapes its output toward the cap. When omitted, the advisor model's default output cap applies and the API doesn't pass a budget.

                        minimum: 1024

                      - `max_uses: optional number or null`

                        Maximum number of times the tool can be used in the API request.

                        minimum: 1

                      - `strict: optional boolean`

                        When true, guarantees schema validation on tool names and inputs

                    - `BetaToolSearchToolBM25_20251119 object`

                      - `type: "tool_search_tool_bm25_20251119" or "tool_search_tool_bm25"`

                        - `"tool_search_tool_bm25_20251119"`

                        - `"tool_search_tool_bm25"`

                      - `name: "tool_search_tool_bm25"`

                        Name of the tool.

                        This is how the tool will be called by the model and in `tool_use` blocks.

                      - `allowed_callers: optional array of "direct" or "code_execution_20250825" or "code_execution_20260120" or "code_execution_20260521"`

                        - `"direct"`

                        - `"code_execution_20250825"`

                        - `"code_execution_20260120"`

                        - `"code_execution_20260521"`

                      - `cache_control: optional BetaCacheControlEphemeral or null`

                        Create a cache control breakpoint at this content block.

                      - `defer_loading: optional boolean`

                        If true, tool will not be included in initial system prompt. Only loaded when returned via tool_reference from tool search.

                      - `strict: optional boolean`

                        When true, guarantees schema validation on tool names and inputs

                    - `BetaToolSearchToolRegex20251119 object`

                      - `type: "tool_search_tool_regex_20251119" or "tool_search_tool_regex"`

                        - `"tool_search_tool_regex_20251119"`

                        - `"tool_search_tool_regex"`

                      - `name: "tool_search_tool_regex"`

                        Name of the tool.

                        This is how the tool will be called by the model and in `tool_use` blocks.

                      - `allowed_callers: optional array of "direct" or "code_execution_20250825" or "code_execution_20260120" or "code_execution_20260521"`

                        - `"direct"`

                        - `"code_execution_20250825"`

                        - `"code_execution_20260120"`

                        - `"code_execution_20260521"`

                      - `cache_control: optional BetaCacheControlEphemeral or null`

                        Create a cache control breakpoint at this content block.

                      - `defer_loading: optional boolean`

                        If true, tool will not be included in initial system prompt. Only loaded when returned via tool_reference from tool search.

                      - `strict: optional boolean`

                        When true, guarantees schema validation on tool names and inputs

                    - `BetaMCPToolset object`

                      Configuration for a group of tools from an MCP server.

                      Allows configuring enabled status and defer_loading for all tools
                      from an MCP server, with optional per-tool overrides.

                      - `type: "mcp_toolset"`

                      - `mcp_server_name: string`

                        Name of the MCP server to configure tools for

                        minLength: 1, maxLength: 255

                      - `cache_control: optional BetaCacheControlEphemeral or null`

                        Create a cache control breakpoint at this content block.

                      - `configs: optional map[BetaMCPToolConfig] or null`

                        Configuration overrides for specific tools, keyed by tool name

                        - `defer_loading: optional boolean`

                        - `enabled: optional boolean`

                      - `default_config: optional BetaMCPToolDefaultConfig`

                        Default configuration applied to all tools from this server

                        - `defer_loading: optional boolean`

                        - `enabled: optional boolean`

                      - `tools: optional array of BetaMCPToolParam or null`

                        The server's tool listing, pinned: when present, the server is not asked for its tools before sampling and exactly these entries, with `default_config` and `configs` applied, are the toolset's tools. Copy it from the `mcp_tool_listing` block of an earlier response.

                        - `input_schema: map[unknown]`

                          The tool's input schema as the MCP server lists it, verbatim.

                        - `name: string`

                          The tool's name as the MCP server lists it (not prefixed with the server name).

                          minLength: 1

                        - `description: optional string or null`

                          The tool's description as the MCP server lists it.

                    - `BetaWaitTool20261101 object`

                      The tool that the model calls when it has nothing to do until a running
                      tool call has a result.

                      Declare it from the first request of a conversation, so that `tools` does not
                      change midway. A request must declare it once `messages` holds a `tool_result`
                      whose `status` is `running`, or a later result for the same call.

                      The API does not wait. After a `wait` call, send your next request when a
                      result is ready, or when any `timeout_seconds` in the `wait` call's input or
                      your `max_wait_seconds` has passed. In that request, answer the `wait` call
                      with a `tool_result` of its own, and send each ready result as a `tool_result`
                      with the `tool_use_id` of the call that it belongs to.

                      - `type: "wait_20261101"`

                      - `name: "wait"`

                        Name of the tool.

                        This is how the tool will be called by the model and in `tool_use` blocks.

                      - `cache_control: optional BetaCacheControlEphemeral or null`

                        Create a cache control breakpoint at this content block.

                      - `max_wait_seconds: optional number`

                        The longest that one wait may last, in seconds. The model is told this limit. The API does not enforce it, so your code must end the wait.

                        minimum: 1, maximum: 86400

              - `cache_control: optional BetaCacheControlEphemeral or null`

                Create a cache control breakpoint at this content block.

            - `BetaRequestToolRemovalBlock object`

              Mid-conversation directive to withdraw a tool.

              `tool` references a tool (or MCP toolset) by name: one declared in the
              request's `tools` or defined earlier in `messages`. It is no longer
              offered to the model from this point in the conversation onward.

              - `type: "tool_removal"`

              - `tool: BetaToolChangeToolReference or BetaToolChangeMCPToolReference or BetaToolChangeMCPToolsetReference`

                - `BetaToolChangeToolReference object`

                  Reference to a single tool, by the name the model uses to call it: a
                  tool declared in `tools` or defined by an earlier `tool_addition`
                  block. Does not accept the composed `{server}_{name}` form the server
                  assigns to MCP-resolved tools; use `mcp_tool_reference` or
                  `mcp_toolset_reference` for those.

                - `BetaToolChangeMCPToolReference object`

                  Reference to a single MCP tool by its server and remote name; the
                  same `server_name`/`name` pair `mcp_tool_use` carries.

                - `BetaToolChangeMCPToolsetReference object`

                  Reference to every tool in the named MCP server's toolset.

              - `cache_control: optional BetaCacheControlEphemeral or null`

                Create a cache control breakpoint at this content block.

        - `BetaRequestToolAdditionBlock object`

          Mid-conversation directive to make a tool available.

          `tool` is a reference to a tool (or MCP toolset) declared in the
          request's `tools`. Under the `inline-tools-2026-09-15` beta it may
          instead be a reference to a tool defined earlier in `messages`, or a
          `tool_definition` object that carries an inline tool definition in
          `definition` (the same object a `tools` entry holds). An `mcp_toolset`
          definition also requires `mcp-client-2026-09-15` or a later MCP beta. The tool is
          offered to the model from this point in the conversation onward.

        - `BetaRequestToolRemovalBlock object`

          Mid-conversation directive to withdraw a tool.

          `tool` references a tool (or MCP toolset) by name: one declared in the
          request's `tools` or defined earlier in `messages`. It is no longer
          offered to the model from this point in the conversation onward.

        - `BetaMCPToolListingBlockParam object`

          The tool listing an MCP server returned while an earlier response was
          produced, as that response carried it. Send the assistant message back
          unchanged, this block included, and the server uses this listing for the
          matching `mcp_toolset` instead of asking the MCP server again.

          - `type: "mcp_tool_listing"`

          - `mcp_server_name: string`

            The name of the MCP server this listing came from, as `mcp_servers` declares it.

            minLength: 1, maxLength: 255

          - `tools: array of BetaMCPToolParam`

            The server's tools, exactly as the response listed them.

            - `input_schema: map[unknown]`

              The tool's input schema as the MCP server lists it, verbatim.

            - `name: string`

              The tool's name as the MCP server lists it (not prefixed with the server name).

              minLength: 1

            - `description: optional string or null`

              The tool's description as the MCP server lists it.

        - `BetaFallbackBlockParam object`

          A `fallback` block echoed back from a prior response.

          Accepted in `messages[].content` and not rendered into the prompt; not
          validated against the request's `fallbacks` chain or top-level `model`.

          When you send the assistant turn back, keep this block in its
          original position. The block marks the boundary between content produced
          before and after a fallback hop, and the server relies on that boundary
          to validate the turn: when thinking runs flank the boundary, omitting
          the block merges them into one span the server cannot validate (the
          request is rejected), and moving it into the middle of a single run is
          likewise rejected; between non-thinking blocks the block's placement has
          no effect on thinking validation.

          Some blocks from before the turn's final `fallback` block must be left
          out when you send the turn back, and no `tool_result` is sent for a
          `tool_use` block you left out.

          See the [refusals and fallback guide](https://platform.claude.com/docs/en/build-with-claude/refusals-and-fallback?sdk=http#continuing-the-conversation) to learn which blocks to keep.

          - `type: "fallback"`

          - `from: BetaFallbackInfoParam`

            Identifies one hop of a fallback transition.

            - `model: Model`

              The model that will complete your prompt.

              See [models](https://docs.anthropic.com/en/docs/models-overview) for additional details and options.

          - `to: BetaFallbackInfoParam`

            Identifies one hop of a fallback transition.

          - `trigger: optional unknown`

            The response block's `trigger`, echoed verbatim. Accepted and ignored by the server; any object or `null` is allowed.

    - `role: "user"`

  - `BetaAssistantMessageParam object`

    - `content: BetaMessageContentParam`

    - `role: "assistant"`

  - `BetaSystemMessageParam object`

    - `role: "system"`

    - `clear_at: optional "next_user_message" or "never" or null`

      How long this system message's text stays in front of the model. `"never"` (the default) renders it on every request that includes it. `"next_user_message"` renders it only for the user turn it follows: once a later `role: "user"` message exists in `messages` the message stays in the array (send it unchanged) but is no longer shown to the model. Only permitted on `role: "system"` messages.

      - `"next_user_message"`

      - `"never"`

    - `content: optional string or array of BetaTextBlockParam or BetaRequestToolAdditionBlock or BetaRequestToolRemovalBlock`

      - `string`

      - `Blocks = array of BetaTextBlockParam or BetaRequestToolAdditionBlock or BetaRequestToolRemovalBlock`

        - `BetaTextBlockParam object`

        - `BetaRequestToolAdditionBlock object`

          Mid-conversation directive to make a tool available.

          `tool` is a reference to a tool (or MCP toolset) declared in the
          request's `tools`. Under the `inline-tools-2026-09-15` beta it may
          instead be a reference to a tool defined earlier in `messages`, or a
          `tool_definition` object that carries an inline tool definition in
          `definition` (the same object a `tools` entry holds). An `mcp_toolset`
          definition also requires `mcp-client-2026-09-15` or a later MCP beta. The tool is
          offered to the model from this point in the conversation onward.

        - `BetaRequestToolRemovalBlock object`

          Mid-conversation directive to withdraw a tool.

          `tool` references a tool (or MCP toolset) by name: one declared in the
          request's `tools` or defined earlier in `messages`. It is no longer
          offered to the model from this point in the conversation onward.

    - `output_config: optional BetaSystemMessageOutputConfig or null`

      Per-message output configuration on a role:"system" input message.

      Fields here apply per-turn; `format` remains top-level only. An
      empty `{}` is accepted on a message that carries content; a message
      with neither content nor output_config fields is rejected.

      - `effort: optional "low" or "medium" or "high" or 2 more or null`

        How much effort the model should put into its response. Higher effort levels may result in more thorough analysis but take longer.

        Valid values are `low`, `medium`, `high`, `xhigh`, or `max`.

        - `"low"`

        - `"medium"`

        - `"high"`

        - `"xhigh"`

        - `"max"`

- `model: Model`

  The model that will complete your prompt.

  See [models](https://docs.anthropic.com/en/docs/models-overview) for additional details and options.

- `billing_policy: optional BetaBillingPolicy or null`

  Declares which organization is billed for this request. `{"type": "billing_policy", "bill_to": "user_profile"}` bills the customer behind the user profile named in the `anthropic-user-profile-id` header, instead of your organization. If that customer has not linked an Anthropic organization to the profile, or has not allowed your organization to bill it, the request is rejected rather than billed to you. Omit the field, or send `"bill_to": "self"` (the default), to be billed as usual.

  Message Batches does not currently support billing the customer behind a user profile. In a batch, omit the field or send `"bill_to": "self"`. A request in a batch that sets `"bill_to": "user_profile"` gets an `errored` result with an `invalid_request_error`, nobody is billed for it, and the batch's other requests run as usual.

  - `type: "billing_policy"`

  - `bill_to: optional BetaBillTo`

    Who is billed. `self`, the default, bills your organization, as if `billing_policy` were omitted. `user_profile` bills the customer behind the user profile the request names; if that customer has not linked an Anthropic organization to the profile, or has not allowed your organization to bill it, the request is rejected rather than billed to you.

    - `"self"`

    - `"user_profile"`

- `cache_control: optional BetaCacheControlEphemeral or null`

  Top-level cache control automatically applies a cache_control marker to the last cacheable block in the request.

- `compaction: optional BetaCompactionConfig or null`

  Compaction configuration.

  When set on `POST /v1/messages`, the request is a compaction request: the conversation in `messages` is summarized and the response holds only the resulting `compaction` block (`stop_reason` `"compaction"`), which later requests send first in `messages` in place of the messages it summarizes. `POST /v1/messages/count_tokens` accepts this parameter and ignores it: the count it returns is for the conversation in `messages` as sent. Cannot be combined with `context_management`.

  - `type: "summarize"`

  - `instructions: optional string or null`

    Replaces the server's default summarization prompt for this request. An empty or whitespace-only value counts as absent.

    maxLength: 16384

- `container: optional BetaContainerParams or string or null`

  Container identifier for reuse across requests.

  - `BetaContainerParams object`

    Container parameters with skills to be loaded.

    - `id: optional string or null`

      Container id

    - `skills: optional array of BetaSkillParams or null`

      List of skills to load in the container

      maxItems: 20

      - `type: "anthropic" or "custom"`

        Type of skill - either 'anthropic' (built-in) or 'custom' (user-defined)

        - `"anthropic"`

        - `"custom"`

      - `skill_id: string`

        Skill ID

        minLength: 1, maxLength: 64

      - `version: optional string`

        Skill version or 'latest' for most recent version

        minLength: 1, maxLength: 64

  - `string`

- `context_management: optional BetaContextManagementConfig or null`

  Context management configuration.

  This allows you to control how Claude manages context across multiple requests, such as whether to clear function results or not.

  - `edits: optional array of BetaClearToolUses20250919Edit or BetaClearThinking20251015Edit or BetaCompact20260112Edit`

    List of context management edits to apply

    - `BetaClearToolUses20250919Edit object`

      - `type: "clear_tool_uses_20250919"`

      - `clear_at_least: optional BetaInputTokensClearAtLeast or null`

        Minimum number of tokens that must be cleared when triggered. Context will only be modified if at least this many tokens can be removed.

        - `type: "input_tokens"`

        - `value: number`

          minimum: 0

      - `clear_tool_inputs: optional boolean or array of string or null`

        Whether to clear all tool inputs (bool) or specific tool inputs to clear (list)

        - `boolean`

        - `array of string`

      - `exclude_tools: optional array of string or null`

        Tool names whose uses are preserved from clearing

      - `keep: optional BetaToolUsesKeep`

        Number of tool uses to retain in the conversation

        - `type: "tool_uses"`

        - `value: number`

          minimum: 0

      - `trigger: optional BetaInputTokensTrigger or BetaToolUsesTrigger`

        Condition that triggers the context management strategy

        - `BetaInputTokensTrigger object`

          - `type: "input_tokens"`

          - `value: number`

            minimum: 1

        - `BetaToolUsesTrigger object`

          - `type: "tool_uses"`

          - `value: number`

            minimum: 1

    - `BetaClearThinking20251015Edit object`

      - `type: "clear_thinking_20251015"`

      - `keep: optional BetaThinkingTurns or BetaAllThinkingTurns or "all"`

        Number of most recent assistant turns to keep thinking blocks for. Older turns will have their thinking blocks removed.

        - `BetaThinkingTurns object`

          - `type: "thinking_turns"`

          - `value: number`

            minimum: 1

        - `BetaAllThinkingTurns object`

          - `type: "all"`

        - `"all"`

    - `BetaCompact20260112Edit object`

      Automatically compact older context when reaching the configured trigger threshold.

      - `type: "compact_20260112"`

      - `instructions: optional string or null`

        Additional instructions for summarization.

      - `pause_after_compaction: optional boolean`

        Whether to pause after compaction and return the compaction block to the user.

      - `trigger: optional BetaInputTokensTrigger or null`

        When to trigger compaction. Defaults to 150000 input tokens.

- `diagnostics: optional BetaDiagnosticsParam or null`

  Request-level diagnostics. Supply `previous_message_id` to have the response include `diagnostics.cache_miss_reason` explaining any prompt-cache divergence from that prior request.

  - `previous_message_id: optional string or null`

    The `id` (`msg_...`) from this client's previous /v1/messages response. The server compares that request's prompt fingerprint against this one and returns `diagnostics.cache_miss_reason` when the prompt-cache prefix could not be reused. Pass `null` on the first turn to opt in without a prior message to compare.

    maxLength: 256

- `fallback_credit_token: optional string or BetaFallbackCreditTokenParam or null`

  The `fallback_credit_token` from a prior refusal's `stop_details`.

  When a preceding request was refused and returned a `fallback_credit_token`,
  pass that code here on the retry to have the retry's cache-creation tokens
  for the prefix that was warm on the refused model billed at the cache-read
  rate. Must be redeemed by the same organization and workspace, with the same
  request body (optionally extended by one appended `assistant` message whose
  content is the partial text — with any trailing whitespace stripped from
  the final text block — and paired server-tool blocks streamed before the
  refusal; the appended-assistant form is not available for requests with
  `output_format` set or forced `tool_choice`), on an eligible fallback
  model, on the same platform,
  and within 5 minutes of the refusal; a mismatch is a 400. A token minted
  mid-server-tool-loop whose partial content was continuable may only be
  redeemed with the appended-assistant form — if an exact-body retry is
  rejected with a 400 saying the token must be redeemed by continuing the
  partial response, retry with the appended-assistant form instead.

  When the appended-assistant form is used on a model that otherwise disallows
  assistant-turn prefill, this token also authorizes that one prefill.

  - `string`

  - `BetaFallbackCreditTokenParam object`

    Object form of `fallback_credit_token`: the token plus a redemption
    mode.

    Requires `anthropic-beta: fallback-credit-2026-07-01`; without that
    header the field accepts the bare string only. The bare string and the
    mode-less object are equivalent (both select `strict`), so wrapping
    an existing token changes nothing by itself.

    - `token: string`

      The opaque `fallback_credit_token` from a prior refusal's `stop_details` — the same string the bare-string form carries.

      minLength: 1, maxLength: 2048

    - `mode: optional "strict" or "best_effort"`

      How a failing token affects the retry. `strict` (the default, and the bare-string behavior): a failing redemption is a 400 and the retry is not served. `best_effort`: the retry is served either way — a token-layer failure no longer rejects the request; the retry proceeds at normal price and the outcome is reported on the response's `usage.fallback_credit`. Two failures stay hard in both modes: a malformed token, and combining `fallback_credit_token` with `fallbacks`.

      - `"strict"`

      - `"best_effort"`

- `fallbacks: optional BetaFallbacksParam or null`

  Opt-in server-side retry on one or more substitute models when the requested model declines for policy reasons. Tried in order: if the first entry also declines, the second is tried, and so on. Some models don't support fallbacks; on those models, a list of fallback models returns a 400 error. See [Server-side fallback](https://platform.claude.com/docs/en/build-with-claude/refusals-and-fallback?sdk=http#server-side-fallback). The string "default" requests the requested model's server-defined default fallback configuration. On a model that doesn't support fallbacks, the request runs on the requested model alone, so a declined request stays declined.

  - `array of BetaFallbackParam`

    - `model: Model`

      The model that will complete your prompt.

      See [models](https://docs.anthropic.com/en/docs/models-overview) for additional details and options.

    - `max_tokens: optional number or null`

      The `max_tokens` for the fallback attempt that uses this `fallbacks` entry's `model`, in place of the request's `max_tokens`. If you leave it out or set it to `null`, the attempt uses the request's `max_tokens`.

      See the [refusals and fallback guide](https://platform.claude.com/docs/en/build-with-claude/refusals-and-fallback?sdk=http#naming-your-own-fallback-models) to learn more about fallback entries.

    - `output_config: optional BetaOutputConfig or null`

      Output parameters for the fallback attempt that uses this `fallbacks` entry's `model`, combined with the request's `output_config` one field at a time.

      - `format`: If you leave it out, the attempt uses the request's `format`. If you set it to `null`, the attempt runs without a format.
      - `effort`: If you leave it out, the attempt uses the request's `effort` when `model` supports that level with the attempt's `thinking`. If the request doesn't set `effort`, if `model` doesn't support the level, or if you set `effort` to `null`, the attempt runs at the default effort of `model`.
      - `task_budget`: If you leave it out, the attempt uses the request's `task_budget` when `model` accepts a task budget of that size. If the request doesn't set `task_budget`, if `model` doesn't accept it, or if you set `task_budget` to `null`, the attempt runs without a task budget.

      Set `output_config` to `null` to run the attempt without a format or a task budget, at the default effort of `model`.

      These rules apply with the `server-side-fallback-2026-07-01` beta header.

      - `effort: optional "low" or "medium" or "high" or 2 more or null`

        How much effort the model should put into its response. Higher effort levels may result in more thorough analysis but take longer.

        Valid values are `low`, `medium`, `high`, `xhigh`, or `max`.

        - `"low"`

        - `"medium"`

        - `"high"`

        - `"xhigh"`

        - `"max"`

      - `format: optional BetaJSONOutputFormat or null`

        A schema to specify Claude's output format in responses. See [structured outputs](https://platform.claude.com/docs/en/build-with-claude/structured-outputs?sdk=http)

        - `type: "json_schema"`

        - `schema: map[unknown]`

          The JSON schema of the format

      - `task_budget: optional BetaTokenTaskBudget or null`

        Configuration for token budget tracking across contexts.

        - `type: "tokens"`

          The budget type. Currently only 'tokens' is supported.

        - `total: number`

          Total token budget across all contexts in the session.

          minimum: 1024

        - `remaining: optional number or null`

          Remaining tokens in the budget. Use this to track usage across contexts when implementing compaction client-side. Defaults to total if not provided.

          minimum: 0

    - `speed: optional "standard" or "fast" or null`

      The inference speed mode for the fallback attempt that uses this `fallbacks` entry's `model`. If you leave it out, the attempt runs at `fast` speed only when the request sets `speed` to `fast` and your organization can use fast mode on `model`.

      Otherwise, or when you set this field to `null`, the attempt runs at `standard` speed.

      These rules apply with the `server-side-fallback-2026-07-01` beta header.

      - `"standard"`

      - `"fast"`

    - `thinking: optional BetaThinkingConfigEnabled or BetaThinkingConfigDisabled or BetaThinkingConfigBetweenTools or BetaThinkingConfigAdaptive or null`

      The thinking configuration for the fallback attempt that uses this `fallbacks` entry's `model`. If you leave it out, the attempt uses the request's `thinking` when `model` supports that thinking `type`.

      If you leave it out and the request's thinking `type` is `between_tools` but `model` doesn't support `between_tools`, the attempt uses `disabled` if `model` supports it. Otherwise, if `model` doesn't support the request's thinking `type`, if the request doesn't set `thinking`, or if you set this field to `null`, the attempt uses the thinking `type` that `model` uses when a request leaves out `thinking`. The request's `thinking.display` still applies where `model` allows it.

      These rules apply with the `server-side-fallback-2026-07-01` beta header.

      - `BetaThinkingConfigEnabled object`

        - `type: "enabled"`

        - `budget_tokens: number`

          Determines how many tokens Claude can use for its internal reasoning process. Larger budgets can enable more thorough analysis for complex problems, improving response quality.

          Must be ≥1024 and less than `max_tokens`.

          See [extended thinking](https://platform.claude.com/docs/en/build-with-claude/extended-thinking?sdk=http) for details.

          minimum: 1024

        - `block_binding: optional BetaThinkingBlockBinding or null`

          Controls for block binding: what happens when a thinking block this request sends back fails the conversation check. `null`, absent or an empty object means every default.

          - `prefix_mismatch_behavior: optional BetaThinkingPrefixMismatchBehavior or null`

            "error" (default) | "drop_block". What happens when a thinking block in `messages` fails the conversation check (it was created in a different conversation, or the messages before it have changed since). "error" fails the request with a 400 error. "drop_block" removes the failing blocks and the request proceeds; each removal is reported in `input_transformations`.

            - `"error"`

            - `"drop_block"`

        - `display: optional "summarized" or "omitted" or "updates" or "titles" or null`

          Controls how thinking content appears in the response. When set to `summarized`, thinking is returned normally. When set to `omitted`, thinking content is redacted but a signature is returned for multi-turn continuity. The default depends on the model; see [Controlling thinking display](https://platform.claude.com/docs/en/build-with-claude/thinking?sdk=http#controlling-thinking-display).

          - `"summarized"`

          - `"omitted"`

          - `"updates"`

          - `"titles"`

      - `BetaThinkingConfigDisabled object`

        - `type: "disabled"`

      - `BetaThinkingConfigBetweenTools object`

        - `type: "between_tools"`

      - `BetaThinkingConfigAdaptive object`

        - `type: "adaptive"`

        - `block_binding: optional BetaThinkingBlockBinding or null`

          Controls for block binding: what happens when a thinking block this request sends back fails the conversation check. `null`, absent or an empty object means every default.

        - `display: optional "summarized" or "omitted" or "updates" or "titles" or null`

          Controls how thinking content appears in the response. When set to `summarized`, thinking is returned normally. When set to `omitted`, thinking content is redacted but a signature is returned for multi-turn continuity. The default depends on the model; see [Controlling thinking display](https://platform.claude.com/docs/en/build-with-claude/thinking?sdk=http#controlling-thinking-display).

          - `"summarized"`

          - `"omitted"`

          - `"updates"`

          - `"titles"`

  - `"default"`

- `inference_geo: optional string or null`

  Specifies the geographic region for inference processing. If not specified, the workspace's `default_inference_geo` is used.

- `mcp_servers: optional array of BetaRequestMCPServerURLDefinition`

  MCP servers to be utilized in this request

  maxItems: 20

  - `type: "url"`

  - `name: string`

  - `url: string`

  - `authorization_token: optional string or null`

  - `tool_configuration: optional BetaRequestMCPServerToolConfiguration or null`

    - `allowed_tools: optional array of string or null`

    - `enabled: optional boolean or null`

- `metadata: optional BetaMetadata`

  An object describing metadata about the request.

  - `user_id: optional string or null`

    An external identifier for the user who is associated with the request.

    This should be a uuid, hash value, or other opaque identifier. Anthropic may use this id to help detect abuse. Do not include any identifying information such as name, email address, or phone number.

    maxLength: 512

- `output_config: optional BetaOutputConfig`

  Configuration options for the model's output, such as the output format.

- `resumption: optional BetaResumptionParam or null`

  With `{"type": "enabled"}`, a response that stops at `max_tokens`, the server timeout, `pause_turn` or a refusal leaves any incomplete block out of `content`, and `stop_details.resumption` says whether a token continues the turn. After a refusal, the token is for another model. `{"type": "disabled"}`, the default, returns no token.

  - `BetaResumptionEnabled object`

    Pause the turn at a limit.

    - `type: "enabled"`

    - `token: optional string or null`

      The token in `stop_details.resumption` of the response that this request continues.

  - `BetaResumptionDisabled object`

    End the response at a limit.

    - `type: "disabled"`

- `server_timeout_minutes: optional number or null`

  How many minutes the server works on the request: an integer from 15 to 60. The default is 60. The value is an upper bound and is not precise. A request that is still running at the timeout ends in a `timeout_error`. With `resumption` enabled, it ends with `stop_reason: "server_timeout"` instead, unless it has no new output or the server cannot stop it cleanly. A client that enables `resumption` can set its own timeout to the same value.

  minimum: 15, maximum: 60

- `service_tier: optional "auto" or "standard_only"`

  Determines whether to use priority capacity (if available) or standard capacity for this request.

  Anthropic offers different levels of service for your API requests. See [service-tiers](https://platform.claude.com/docs/en/api/service-tiers?sdk=http) for details.

  - `"auto"`

  - `"standard_only"`

- `speed: optional "standard" or "fast" or null`

  The inference speed mode for this request. `"fast"` enables high output-tokens-per-second inference.

  Some models require the `fast-mode-2026-02-01` beta header when `speed` is `"fast"`. See [fast mode](https://platform.claude.com/docs/en/build-with-claude/fast-mode?sdk=http) for which models.

  - `"standard"`

  - `"fast"`

- `stop_sequences: optional array of string`

  Custom text sequences that will cause the model to stop generating.

  Our models will normally stop when they have naturally completed their turn, which will result in a response `stop_reason` of `"end_turn"`.

  If you want the model to stop generating when it encounters custom strings of text, you can use the `stop_sequences` parameter. If the model encounters one of the custom sequences, the response `stop_reason` value will be `"stop_sequence"` and the response `stop_sequence` value will contain the matched stop sequence.

- `stream: optional boolean`

  Whether to incrementally stream the response using server-sent events. When `true`, SDKs return a raw event stream.

  In the TypeScript, Python and Ruby SDKs, the recommended way to stream is `messages.stream()`. It sets `stream` for you and accumulates the events into the final message. See [Streaming with SDKs](https://platform.claude.com/docs/en/build-with-claude/streaming?sdk=http#streaming-with-sdks) for an example in each language.

- `system: optional string or array of BetaTextBlockParam`

  System prompt.

  A system prompt is a way of providing context and instructions to Claude, such as specifying a particular goal or role. See our [guide to system prompts](https://platform.claude.com/docs/en/build-with-claude/prompt-engineering/claude-prompting-best-practices?sdk=http#give-claude-a-role).

  - `string`

  - `array of BetaTextBlockParam`

    - `type: "text"`

    - `text: string`

      minLength: 1

    - `cache_control: optional BetaCacheControlEphemeral or null`

      Create a cache control breakpoint at this content block.

    - `citations: optional array of BetaTextCitationParam or null`

- `thinking: optional BetaThinkingConfigParam`

  Configuration for Claude's thinking.

  With `{"type": "adaptive"}`, Claude decides when and how much to think. With `{"type": "enabled"}` (manual extended thinking), you set a `budget_tokens` of at least 1,024. Thinking tokens count toward your `max_tokens` limit.

  Which `type` values are accepted, and what happens when you omit `thinking`, depend on the model. See [thinking](https://platform.claude.com/docs/en/build-with-claude/thinking?sdk=http#configuring-thinking) for each model's behavior.

  - `BetaThinkingConfigEnabled object`

  - `BetaThinkingConfigDisabled object`

  - `BetaThinkingConfigBetweenTools object`

  - `BetaThinkingConfigAdaptive object`

- `thread: optional BetaMessageThreadParam or null`

  Server-held conversation state (a Thread). `{"type": "create"}` asks the server to hold this conversation's state under the response's `id`; `{"type": "continue", "previous_message_id": ...}` resumes from a previous response so only the new turn's messages are sent. The response shape is unchanged.

  - `BetaThreadCreateParams object`

    Start holding conversation state under this response's `id`.

    - `type: "create"`

  - `BetaThreadContinueParams object`

    Resume from the response named by `previous_message_id`.

    - `type: "continue"`

    - `previous_message_id: string`

      The `id` of the previous response in this Thread.

- `tool_choice: optional BetaToolChoice`

  How the model should use the provided tools. The model can use a specific tool, any available tool, decide by itself, or not use tools at all.

  - `BetaToolChoiceAuto object`

    The model will automatically decide whether to use tools.

    - `type: "auto"`

    - `disable_parallel_tool_use: optional boolean`

      Whether to disable parallel tool use.

      Defaults to `false`. If set to `true`, the model will output at most one tool use.

  - `BetaToolChoiceAny object`

    The model will use any available tools.

    - `type: "any"`

    - `disable_parallel_tool_use: optional boolean`

      Whether to disable parallel tool use.

      Defaults to `false`. If set to `true`, the model will output exactly one tool use.

  - `BetaToolChoiceTool object`

    The model will use the specified tool with `tool_choice.name`.

    - `type: "tool"`

    - `name: string`

      The name of the tool to use.

    - `disable_parallel_tool_use: optional boolean`

      Whether to disable parallel tool use.

      Defaults to `false`. If set to `true`, the model will output exactly one tool use.

  - `BetaToolChoiceNone object`

    The model will not be allowed to use tools.

    - `type: "none"`

- `tools: optional array of BetaToolUnion`

  Definitions of tools that the model may use.

  If you include `tools` in your API request, the model may return `tool_use` content blocks that represent the model's use of those tools. You can then run those tools using the tool input generated by the model and then optionally return results back to the model using `tool_result` content blocks.

  There are two types of tools: **client tools** and **server tools**. The behavior described below applies to client tools. For [server tools](https://platform.claude.com/docs/en/agents-and-tools/tool-use/server-tools?sdk=http), see their individual documentation as each has its own behavior (e.g., the [web search tool](https://platform.claude.com/docs/en/agents-and-tools/tool-use/web-search-tool?sdk=http)).

  Each tool definition includes:

  * `name`: Name of the tool.
  * `description`: Optional, but strongly-recommended description of the tool.
  * `input_schema`: [JSON schema](https://json-schema.org/draft/2020-12) for the tool `input` shape that the model will produce in `tool_use` output content blocks.

  For example, if you defined `tools` as:

  ```json
  [
    {
      "name": "get_stock_price",
      "description": "Get the current stock price for a given ticker symbol.",
      "input_schema": {
        "type": "object",
        "properties": {
          "ticker": {
            "type": "string",
            "description": "The stock ticker symbol, e.g. AAPL for Apple Inc."
          }
        },
        "required": ["ticker"]
      }
    }
  ]
  ```

  And then asked the model "What's the S&P 500 at today?", the model might produce `tool_use` content blocks in the response like this:

  ```json
  [
    {
      "type": "tool_use",
      "id": "toolu_01D7FLrfh4GYq7yT1ULFeyMV",
      "name": "get_stock_price",
      "input": { "ticker": "^GSPC" }
    }
  ]
  ```

  You might then run your `get_stock_price` tool with `{"ticker": "^GSPC"}` as an input, and return the following back to the model in a subsequent `user` message:

  ```json
  [
    {
      "type": "tool_result",
      "tool_use_id": "toolu_01D7FLrfh4GYq7yT1ULFeyMV",
      "content": "259.75 USD"
    }
  ]
  ```

  Tools can be used for workflows that include running client-side tools and functions, or more generally whenever you want the model to produce a particular JSON structure of output.

  See our [guide](https://platform.claude.com/docs/en/agents-and-tools/tool-use/overview?sdk=http) for more details.

  - `BetaTool object`

  - `BetaToolBash20241022 object`

  - `BetaToolBash20250124 object`

  - `BetaCodeExecutionTool20250522 object`

  - `BetaCodeExecutionTool20250825 object`

  - `BetaCodeExecutionTool20260120 object`

    A `tools` entry for the code execution tool, version `code_execution_20260120`. It adds REPL state persistence to version `code_execution_20250825`.

    REPL state persistence applies with programmatic tool calling. With it, the Python interpreter state, such as variable bindings, persists across requests that reuse the container.

    See the [code execution tool guide](https://platform.claude.com/docs/en/agents-and-tools/tool-use/code-execution-tool?sdk=http#tool-versions) to learn what each tool version adds.

  - `BetaCodeExecutionTool20260521 object`

    Code execution tool with REPL state persistence.

  - `BetaBrowserToolset20260801 object`

    The browser toolset: a single `tools[]` entry (carrying no
    `name`) that declares the browser tool family. The model is served
    the family's tool with any members disabled via `configs` removed
    from its schema.

  - `BetaToolComputerUse20241022 object`

  - `BetaMemoryTool20250818 object`

  - `BetaToolComputerUse20250124 object`

  - `BetaToolTextEditor20241022 object`

  - `BetaToolComputerUse20251124 object`

  - `BetaComputerToolset20260801 object`

    The computer toolset: a single `tools[]` entry (carrying no
    `name`) that declares the computer tool family. The model is
    served the family's tool with any members disabled via `configs`
    removed from its schema. Every member is enabled by default, zoom
    included. The single-tool options `display_number` and
    `enable_zoom` are not fields of a toolset entry — it carries only
    `type`, `configs`, and `cache_control`; zoom is controlled
    via `configs.zoom.enabled`.

  - `BetaToolTextEditor20250124 object`

  - `BetaToolTextEditor20250429 object`

  - `BetaToolTextEditor20250728 object`

  - `BetaWebSearchTool20250305 object`

  - `BetaWebFetchTool20250910 object`

  - `BetaWebSearchTool20260209 object`

  - `BetaWebFetchTool20260209 object`

  - `BetaWebFetchTool20260309 object`

    Web fetch tool with use_cache parameter for bypassing cached content.

  - `BetaWebSearchTool20260318 object`

  - `BetaWebFetchTool20260318 object`

  - `BetaAdvisorTool20260301 object`

  - `BetaToolSearchToolBM25_20251119 object`

  - `BetaToolSearchToolRegex20251119 object`

  - `BetaMCPToolset object`

    Configuration for a group of tools from an MCP server.

    Allows configuring enabled status and defer_loading for all tools
    from an MCP server, with optional per-tool overrides.

  - `BetaWaitTool20261101 object`

    The tool that the model calls when it has nothing to do until a running
    tool call has a result.

    Declare it from the first request of a conversation, so that `tools` does not
    change midway. A request must declare it once `messages` holds a `tool_result`
    whose `status` is `running`, or a later result for the same call.

    The API does not wait. After a `wait` call, send your next request when a
    result is ready, or when any `timeout_seconds` in the `wait` call's input or
    your `max_wait_seconds` has passed. In that request, answer the `wait` call
    with a `tool_result` of its own, and send each ready result as a `tool_result`
    with the `tool_use_id` of the call that it belongs to.

- `output_format: optional BetaJSONOutputFormat or null`

  **Deprecated**: Use `output_config.format` instead. This parameter will be removed in a future release.

  A schema to specify Claude's output format in responses. `output_config.format` replaces this parameter. See [structured outputs](https://platform.claude.com/docs/en/build-with-claude/structured-outputs?sdk=http)

## Returns

- `BetaMessage object`

  - `type: "message"`

    Object type.

    For Messages, this is always `"message"`.

    default: message

  - `id: string`

    Unique object identifier.

    The format and length of IDs may change over time.

  - `container: BetaContainer or null`

    Information about the container used in this request.

    This will be non-null if a container tool (e.g. code execution) was used.

    - `id: string`

      Identifier for the container used in this request

    - `expires_at: string`

      The time at which the container will expire.

      format: date-time

    - `skills: array of BetaContainerSkill or null`

      Skills loaded in the container

      - `type: "anthropic" or "custom"`

        Type of skill - either 'anthropic' (built-in) or 'custom' (user-defined)

        - `"anthropic"`

        - `"custom"`

      - `skill_id: string`

        Skill ID

        minLength: 1, maxLength: 64

      - `version: string`

        The resolved version: a skill version ID for custom skills.

        minLength: 1, maxLength: 64

  - `content: array of BetaContentBlock`

    Content generated by the model.

    This is an array of content blocks, each of which has a `type` that determines its shape.

    Example:

    ```json
    [{"type": "text", "text": "Hi, I'm Claude."}]
    ```

    If the request input `messages` ended with an `assistant` turn, then the response `content` will continue directly from that last turn. You can use this to constrain the model's output.

    For example, if the input `messages` were:

    ```json
    [
      {"role": "user", "content": "What's the Greek name for Sun? (A) Sol (B) Helios (C) Sun"},
      {"role": "assistant", "content": "The best answer is ("}
    ]
    ```

    Then the response `content` might be:

    ```json
    [{"type": "text", "text": "B)"}]
    ```

    - `BetaTextBlock object`

      - `type: "text"`

        default: text

      - `citations: array of BetaTextCitation or null`

        Citations supporting the text block.

        The type of citation returned will depend on the type of document being cited. Citing a PDF results in `page_location`, plain text results in `char_location`, and content document results in `content_block_location`.

        - `BetaCitationCharLocation object`

          - `type: "char_location"`

            default: char_location

          - `cited_text: string`

          - `document_index: number`

            minimum: 0

          - `document_title: string or null`

          - `end_char_index: number`

          - `file_id: string or null`

          - `start_char_index: number`

            minimum: 0

        - `BetaCitationPageLocation object`

          - `type: "page_location"`

            default: page_location

          - `cited_text: string`

          - `document_index: number`

            minimum: 0

          - `document_title: string or null`

          - `end_page_number: number`

          - `file_id: string or null`

          - `start_page_number: number`

            minimum: 1

        - `BetaCitationContentBlockLocation object`

          - `type: "content_block_location"`

            default: content_block_location

          - `cited_text: string`

            The full text of the cited block range, concatenated.

            Always equals the contents of `content[start_block_index:end_block_index]` joined together. The text block is the minimal citable unit; this field is never a substring of a single block. Not counted toward output tokens, and not counted toward input tokens when sent back in subsequent turns.

          - `document_index: number`

            minimum: 0

          - `document_title: string or null`

          - `end_block_index: number`

            Exclusive 0-based end index of the cited block range in the source's `content` array.

            Always greater than `start_block_index`; a single-block citation has `end_block_index = start_block_index + 1`.

          - `file_id: string or null`

          - `start_block_index: number`

            0-based index of the first cited block in the source's `content` array.

            minimum: 0

        - `BetaCitationsWebSearchResultLocation object`

          - `type: "web_search_result_location"`

            default: web_search_result_location

          - `cited_text: string`

          - `encrypted_index: string`

          - `title: string or null`

            maxLength: 512

          - `url: string`

        - `BetaCitationSearchResultLocation object`

          - `type: "search_result_location"`

            default: search_result_location

          - `cited_text: string`

            The full text of the cited block range, concatenated.

            Always equals the contents of `content[start_block_index:end_block_index]` joined together. The text block is the minimal citable unit; this field is never a substring of a single block. Not counted toward output tokens, and not counted toward input tokens when sent back in subsequent turns.

          - `end_block_index: number`

            Exclusive 0-based end index of the cited block range in the source's `content` array.

            Always greater than `start_block_index`; a single-block citation has `end_block_index = start_block_index + 1`.

          - `search_result_index: number`

            0-based index of the cited search result among all `search_result` content blocks in the request, in the order they appear across messages and tool results.

            Counted separately from `document_index`; server-side web search results are not included in this count.

            minimum: 0

          - `source: string`

          - `start_block_index: number`

            0-based index of the first cited block in the source's `content` array.

            minimum: 0

          - `title: string or null`

      - `text: string`

    - `BetaThinkingBlock object`

      - `type: "thinking"`

        default: thinking

      - `signature: string`

        A value used to verify that this thinking block was generated by Claude when it is passed back to the API.

        This is an opaque field and should not be interpreted or parsed. When passing thinking blocks back to the API (required when using tools with extended thinking), pass them back exactly as received, with this field intact.

        See [extended thinking](https://platform.claude.com/docs/en/build-with-claude/extended-thinking?sdk=http) for details.

      - `thinking: string`

        The text of Claude's thinking process for this block.

    - `BetaRedactedThinkingBlock object`

      - `type: "redacted_thinking"`

        default: redacted_thinking

      - `data: string`

        The contents of this redacted thinking block, returned when portions of the model's thinking were safety-redacted. This field is opaque and encrypted, with no readable content.

        Pass `redacted_thinking` blocks back to the API unchanged when continuing a multi-turn conversation.

        See [extended thinking](https://platform.claude.com/docs/en/build-with-claude/extended-thinking?sdk=http#redacted-thinking-blocks) for details.

    - `BetaToolUseBlock object`

      - `type: "tool_use"`

        default: tool_use

      - `id: string`

        pattern: ^[a-zA-Z0-9_-]+$

      - `input: map[unknown]`

      - `name: string`

        minLength: 1

      - `caller: optional BetaDirectCaller or BetaServerToolCaller or BetaServerToolCaller20260120`

        - `BetaDirectCaller object`

          Tool invocation directly from the model.

          - `type: "direct"`

        - `BetaServerToolCaller object`

          Tool invocation generated by a server-side tool.

          - `type: "code_execution_20250825"`

          - `tool_id: string`

            pattern: ^srvtoolu_[a-zA-Z0-9_]+$

        - `BetaServerToolCaller20260120 object`

          - `type: "code_execution_20260120"`

          - `tool_id: string`

            pattern: ^srvtoolu_[a-zA-Z0-9_]+$

      - `toolset_name: optional string or null`

        For a toolset member tool_use, the toolset family.

        minLength: 1, maxLength: 64, pattern: ^[a-zA-Z0-9_-]+$

    - `BetaServerToolUseBlock object`

      - `type: "server_tool_use"`

        default: server_tool_use

      - `id: string`

        pattern: ^srvtoolu_[a-zA-Z0-9_]+$

      - `input: map[unknown]`

      - `name: "advisor" or "web_search" or "web_fetch" or 5 more`

        - `"advisor"`

        - `"web_search"`

        - `"web_fetch"`

        - `"code_execution"`

        - `"bash_code_execution"`

        - `"text_editor_code_execution"`

        - `"tool_search_tool_regex"`

        - `"tool_search_tool_bm25"`

      - `caller: optional BetaDirectCaller or BetaServerToolCaller or BetaServerToolCaller20260120`

        - `BetaDirectCaller object`

          Tool invocation directly from the model.

        - `BetaServerToolCaller object`

          Tool invocation generated by a server-side tool.

        - `BetaServerToolCaller20260120 object`

    - `BetaWebSearchToolResultBlock object`

      - `type: "web_search_tool_result"`

        default: web_search_tool_result

      - `content: BetaWebSearchToolResultBlockContent`

        - `BetaWebSearchToolResultErrorObject object`

          - `type: "web_search_tool_result_error"`

            default: web_search_tool_result_error

          - `error_code: BetaWebSearchToolResultErrorCode`

            - `"invalid_tool_input"`

            - `"unavailable"`

            - `"max_uses_exceeded"`

            - `"too_many_requests"`

            - `"query_too_long"`

            - `"request_too_large"`

        - `array of BetaWebSearchResultBlock`

          - `type: "web_search_result"`

            default: web_search_result

          - `encrypted_content: string`

          - `page_age: string or null`

          - `title: string`

          - `url: string`

      - `tool_use_id: string`

        pattern: ^srvtoolu_[a-zA-Z0-9_]+$

      - `caller: optional BetaDirectCaller or BetaServerToolCaller or BetaServerToolCaller20260120`

        - `BetaDirectCaller object`

          Tool invocation directly from the model.

        - `BetaServerToolCaller object`

          Tool invocation generated by a server-side tool.

        - `BetaServerToolCaller20260120 object`

    - `BetaWebFetchToolResultBlock object`

      - `type: "web_fetch_tool_result"`

        default: web_fetch_tool_result

      - `content: BetaWebFetchToolResultErrorBlock or BetaWebFetchBlock`

        - `BetaWebFetchToolResultErrorBlock object`

          - `type: "web_fetch_tool_result_error"`

            default: web_fetch_tool_result_error

          - `error_code: BetaWebFetchToolResultErrorCode`

            - `"invalid_tool_input"`

            - `"url_too_long"`

            - `"url_not_allowed"`

            - `"url_not_in_prior_context"`

            - `"url_not_accessible"`

            - `"unsupported_content_type"`

            - `"too_many_requests"`

            - `"max_uses_exceeded"`

            - `"unavailable"`

            - `"content_too_large"`

        - `BetaWebFetchBlock object`

          - `type: "web_fetch_result"`

            default: web_fetch_result

          - `content: BetaDocumentBlock`

            - `type: "document"`

              default: document

            - `citations: BetaCitationConfig or null`

              Citation configuration for the document

              - `enabled: boolean`

                default: false

            - `source: BetaBase64PDFSource or BetaPlainTextSource`

              - `BetaBase64PDFSource object`

                - `type: "base64"`

                - `data: string`

                  format: byte

                - `media_type: "application/pdf"`

              - `BetaPlainTextSource object`

                - `type: "text"`

                - `data: string`

                - `media_type: "text/plain"`

            - `title: string or null`

              The title of the document

          - `retrieved_at: string or null`

            ISO 8601 timestamp when the content was retrieved

          - `url: string`

            Fetched content URL

      - `tool_use_id: string`

        pattern: ^srvtoolu_[a-zA-Z0-9_]+$

      - `caller: optional BetaDirectCaller or BetaServerToolCaller or BetaServerToolCaller20260120`

        - `BetaDirectCaller object`

          Tool invocation directly from the model.

        - `BetaServerToolCaller object`

          Tool invocation generated by a server-side tool.

        - `BetaServerToolCaller20260120 object`

    - `BetaAdvisorToolResultBlock object`

      - `type: "advisor_tool_result"`

        default: advisor_tool_result

      - `content: BetaAdvisorToolResultErrorObject or BetaAdvisorResultBlock or BetaAdvisorRedactedResultBlock`

        - `BetaAdvisorToolResultErrorObject object`

          - `type: "advisor_tool_result_error"`

            default: advisor_tool_result_error

          - `error_code: "max_uses_exceeded" or "prompt_too_long" or "too_many_requests" or 4 more`

            - `"max_uses_exceeded"`

            - `"prompt_too_long"`

            - `"too_many_requests"`

            - `"overloaded"`

            - `"unavailable"`

            - `"execution_time_exceeded"`

            - `"model_not_found"`

        - `BetaAdvisorResultBlock object`

          - `type: "advisor_result"`

            default: advisor_result

          - `stop_reason: string or null`

            The advisor sub-inference's stop reason (same values as the top-level message `stop_reason`). `max_tokens` indicates the advisor's output was truncated at the tool's `max_tokens` value or the advisor model's policy cap.

          - `text: string`

        - `BetaAdvisorRedactedResultBlock object`

          - `type: "advisor_redacted_result"`

            default: advisor_redacted_result

          - `encrypted_content: string`

            Opaque blob containing the advisor's output. Round-trip verbatim; do not inspect or modify.

          - `stop_reason: string or null`

            The advisor sub-inference's stop reason (same values as the top-level message `stop_reason`).

      - `tool_use_id: string`

        pattern: ^srvtoolu_[a-zA-Z0-9_]+$

    - `BetaCodeExecutionToolResultBlock object`

      - `type: "code_execution_tool_result"`

        default: code_execution_tool_result

      - `content: BetaCodeExecutionToolResultBlockContent`

        - `BetaCodeExecutionToolResultErrorObject object`

          - `type: "code_execution_tool_result_error"`

            default: code_execution_tool_result_error

          - `error_code: BetaCodeExecutionToolResultErrorCode`

            - `"invalid_tool_input"`

            - `"unavailable"`

            - `"too_many_requests"`

            - `"execution_time_exceeded"`

        - `BetaCodeExecutionResultBlock object`

          - `type: "code_execution_result"`

            default: code_execution_result

          - `content: array of BetaCodeExecutionOutputBlock`

            - `type: "code_execution_output"`

              default: code_execution_output

            - `file_id: string`

          - `return_code: number`

          - `stderr: string`

          - `stdout: string`

        - `BetaEncryptedCodeExecutionResultBlock object`

          The output and exit code of Python code that Claude ran with the code execution tool, with standard output in encrypted form.

          The API returns this block in place of `code_execution_result` when the code called the web search tool.

          See the [programmatic tool calling guide](https://platform.claude.com/docs/en/agents-and-tools/tool-use/programmatic-tool-calling?sdk=http) to learn more about programmatic tool calling.

          - `type: "encrypted_code_execution_result"`

            default: encrypted_code_execution_result

          - `content: array of BetaCodeExecutionOutputBlock`

            - `type: "code_execution_output"`

              default: code_execution_output

            - `file_id: string`

          - `encrypted_stdout: string`

          - `return_code: number`

          - `stderr: string`

      - `tool_use_id: string`

        pattern: ^srvtoolu_[a-zA-Z0-9_]+$

    - `BetaBashCodeExecutionToolResultBlock object`

      - `type: "bash_code_execution_tool_result"`

        default: bash_code_execution_tool_result

      - `content: BetaBashCodeExecutionToolResultErrorObject or BetaBashCodeExecutionResultBlock`

        - `BetaBashCodeExecutionToolResultErrorObject object`

          - `type: "bash_code_execution_tool_result_error"`

            default: bash_code_execution_tool_result_error

          - `error_code: "invalid_tool_input" or "unavailable" or "too_many_requests" or 2 more`

            - `"invalid_tool_input"`

            - `"unavailable"`

            - `"too_many_requests"`

            - `"execution_time_exceeded"`

            - `"output_file_too_large"`

        - `BetaBashCodeExecutionResultBlock object`

          - `type: "bash_code_execution_result"`

            default: bash_code_execution_result

          - `content: array of BetaBashCodeExecutionOutputBlock`

            - `type: "bash_code_execution_output"`

              default: bash_code_execution_output

            - `file_id: string`

          - `return_code: number`

          - `stderr: string`

          - `stdout: string`

      - `tool_use_id: string`

        pattern: ^srvtoolu_[a-zA-Z0-9_]+$

    - `BetaTextEditorCodeExecutionToolResultBlock object`

      - `type: "text_editor_code_execution_tool_result"`

        default: text_editor_code_execution_tool_result

      - `content: BetaTextEditorCodeExecutionToolResultErrorObject or BetaTextEditorCodeExecutionViewResultBlock or BetaTextEditorCodeExecutionCreateResultBlock or BetaTextEditorCodeExecutionStrReplaceResultBlock`

        - `BetaTextEditorCodeExecutionToolResultErrorObject object`

          - `type: "text_editor_code_execution_tool_result_error"`

            default: text_editor_code_execution_tool_result_error

          - `error_code: "invalid_tool_input" or "unavailable" or "too_many_requests" or 2 more`

            - `"invalid_tool_input"`

            - `"unavailable"`

            - `"too_many_requests"`

            - `"execution_time_exceeded"`

            - `"file_not_found"`

          - `error_message: string or null`

        - `BetaTextEditorCodeExecutionViewResultBlock object`

          - `type: "text_editor_code_execution_view_result"`

            default: text_editor_code_execution_view_result

          - `content: string`

          - `file_type: "text" or "image" or "pdf"`

            - `"text"`

            - `"image"`

            - `"pdf"`

          - `num_lines: number or null`

          - `start_line: number or null`

          - `total_lines: number or null`

        - `BetaTextEditorCodeExecutionCreateResultBlock object`

          - `type: "text_editor_code_execution_create_result"`

            default: text_editor_code_execution_create_result

          - `is_file_update: boolean`

        - `BetaTextEditorCodeExecutionStrReplaceResultBlock object`

          - `type: "text_editor_code_execution_str_replace_result"`

            default: text_editor_code_execution_str_replace_result

          - `lines: array of string or null`

          - `new_lines: number or null`

          - `new_start: number or null`

          - `old_lines: number or null`

          - `old_start: number or null`

      - `tool_use_id: string`

        pattern: ^srvtoolu_[a-zA-Z0-9_]+$

    - `BetaToolSearchToolResultBlock object`

      - `type: "tool_search_tool_result"`

        default: tool_search_tool_result

      - `content: BetaToolSearchToolResultErrorObject or BetaToolSearchToolSearchResultBlock`

        - `BetaToolSearchToolResultErrorObject object`

          - `type: "tool_search_tool_result_error"`

            default: tool_search_tool_result_error

          - `error_code: "invalid_tool_input" or "unavailable" or "too_many_requests" or "execution_time_exceeded"`

            - `"invalid_tool_input"`

            - `"unavailable"`

            - `"too_many_requests"`

            - `"execution_time_exceeded"`

          - `error_message: string or null`

        - `BetaToolSearchToolSearchResultBlock object`

          - `type: "tool_search_tool_search_result"`

            default: tool_search_tool_search_result

          - `tool_references: array of BetaToolReferenceBlock`

            - `type: "tool_reference"`

              default: tool_reference

            - `tool_name: string`

              minLength: 1, maxLength: 256, pattern: ^[a-zA-Z0-9_-]{1,256}$

      - `tool_use_id: string`

        pattern: ^srvtoolu_[a-zA-Z0-9_]+$

    - `BetaMCPToolUseBlock object`

      - `type: "mcp_tool_use"`

        default: mcp_tool_use

      - `id: string`

        pattern: ^[a-zA-Z0-9_-]+$

      - `input: map[unknown]`

      - `name: string`

        The name of the MCP tool

      - `server_name: string`

        The name of the MCP server

    - `BetaMCPToolResultBlock object`

      - `type: "mcp_tool_result"`

        default: mcp_tool_result

      - `content: string or array of BetaMCPToolResultContent`

        - `string`

        - `BetaMCPToolResultBlockContent = array of BetaMCPToolResultContent`

          - `BetaTextBlock object`

          - `BetaMCPToolResultImageBlock object`

            An image that an MCP tool returned. A `text` block takes the place of an image that is left out.

            - `type: "image"`

              default: image

            - `source: BetaBase64ImageSource`

              The image's media type and base64 data.

              - `BetaBase64ImageSource object`

                - `type: "base64"`

                - `data: string`

                  format: byte

                - `media_type: "image/jpeg" or "image/png" or "image/gif" or "image/webp"`

                  - `"image/jpeg"`

                  - `"image/png"`

                  - `"image/gif"`

                  - `"image/webp"`

      - `is_error: boolean`

        default: false

      - `tool_use_id: string`

        pattern: ^[a-zA-Z0-9_-]+$

    - `BetaContainerUploadBlock object`

      Response model for a file uploaded to the container.

      - `type: "container_upload"`

        default: container_upload

      - `file_id: string`

    - `BetaCompactionBlock object`

      A summary that stands in for the messages it summarizes.

      A block that carries a `signature` (the compact-2026-09-04 beta) never has
      null content. A block without a `signature` has null content when no
      summary was produced. A block with null content can be sent back as
      returned, and the server ignores it.

      - `type: "compaction"`

        default: compaction

      - `content: string or null`

        The summary text, or null when no summary was produced. Never null on a block that carries a `signature`.

      - `encrypted_content: string or null`

        Opaque metadata from prior compaction, to be round-tripped verbatim

      - `signature: optional string or null`

        Signature over the summary, to be sent back with the block verbatim

      - `tool_changes: optional array of BetaResponseToolAdditionBlock or BetaResponseToolRemovalBlock or null`

        Under compact-2026-09-04, the `tool_addition` and `tool_removal` blocks that take the request's `tools` to the tool set in effect when the summarized messages end. Absent, never `[]`, when those messages held no tool block or the server did not record the changes. The request's `tools` then apply after the summary, and a caller that still needs the changes sends them itself in a `role: "system"` message after the block. Send the block back unchanged. `null` and `[]` sent back mean absent.

        - `BetaResponseToolAdditionBlock object`

          An entry of a `compaction` block's `tool_changes`: a tool the
          compacted range made available, as a reference to a `tools` entry or
          MCP toolset, or as the tool definition in effect at the end of the
          range, by value. Send it back unchanged.

          - `type: "tool_addition"`

            default: tool_addition

          - `tool: BetaResponseToolChangeToolReference or BetaResponseToolChangeMCPToolReference or BetaResponseToolChangeMCPToolsetReference or BetaToolChangeToolDefinition`

            The tool made available: a reference to a `tools` entry or MCP toolset, or a `tool_definition` carrying the definition by value.

            - `BetaResponseToolChangeToolReference object`

              Reference to a single tool, by the name the model uses to call it, as
              a `compaction` block's `tool_changes` entry reports it: a tool
              declared in `tools` or defined by an earlier `tool_addition` block.
              Send it back unchanged with the block.

              - `type: "tool_reference"`

                default: tool_reference

              - `name: string`

            - `BetaResponseToolChangeMCPToolReference object`

              Reference to a single MCP tool, by its server and its name on that
              server, as a `compaction` block's `tool_changes` entry reports it.
              Send it back unchanged with the block.

              - `type: "mcp_tool_reference"`

                default: mcp_tool_reference

              - `name: string`

              - `server_name: string`

            - `BetaResponseToolChangeMCPToolsetReference object`

              Reference to every tool in the named MCP server's toolset, as a
              `compaction` block's `tool_changes` entry reports it. Send it back
              unchanged with the block.

              - `type: "mcp_toolset_reference"`

                default: mcp_toolset_reference

              - `server_name: string`

            - `BetaToolChangeToolDefinition object`

              A tool defined by value, as a `compaction` block's `tool_changes` entry
              reports it: `definition` is the tool's definition as it was sent, in the
              form of a `tools` entry, without `cache_control`. Send it back unchanged
              with the block.

              - `type: "tool_definition"`

                default: tool_definition

              - `definition: BetaResponseToolUnion`

                - `BetaResponseTool object`

                  A custom tool definition, as sent.

                  - `type: optional "custom" or null`

                  - `input_schema: BetaResponseToolInputSchema`

                    [JSON schema](https://json-schema.org/draft/2020-12) for this tool's input.

                    This defines the shape of the `input` that your tool accepts and that the model will produce.

                    - `type: "object"`

                    - `properties: optional map[unknown] or null`

                    - `required: optional array of string or null`

                  - `name: string`

                    Name of the tool.

                    This is how the tool will be called by the model and in `tool_use` blocks.

                    minLength: 1, maxLength: 128, pattern: ^[a-zA-Z0-9_-]{1,128}$

                  - `allowed_callers: optional array of "direct" or "code_execution_20250825" or "code_execution_20260120" or "code_execution_20260521"`

                    - `"direct"`

                    - `"code_execution_20250825"`

                    - `"code_execution_20260120"`

                    - `"code_execution_20260521"`

                  - `defer_loading: optional boolean`

                    If true, tool will not be included in initial system prompt. Only loaded when returned via tool_reference from tool search.

                  - `description: optional string`

                    Description of what this tool does.

                    Tool descriptions should be as detailed as possible. The more information that the model has about what the tool is and how to use it, the better it will perform. You can use natural language descriptions to reinforce important aspects of the tool input JSON schema.

                  - `eager_input_streaming: optional boolean or null`

                    Enable eager input streaming for this tool. When true, tool input parameters will be streamed incrementally as they are generated, and types will be inferred on-the-fly rather than buffering the full JSON output. When false, streaming is disabled for this tool even if the fine-grained-tool-streaming beta is active. When null (default), uses the default behavior based on beta headers.

                  - `input_examples: optional array of map[unknown]`

                  - `strict: optional boolean`

                    When true, guarantees schema validation on tool names and inputs

                - `BetaToolBash20241022 object`

                  - `type: "bash_20241022"`

                  - `name: "bash"`

                    Name of the tool.

                    This is how the tool will be called by the model and in `tool_use` blocks.

                  - `allowed_callers: optional array of "direct" or "code_execution_20250825" or "code_execution_20260120" or "code_execution_20260521"`

                    - `"direct"`

                    - `"code_execution_20250825"`

                    - `"code_execution_20260120"`

                    - `"code_execution_20260521"`

                  - `cache_control: optional BetaCacheControlEphemeral or null`

                    Create a cache control breakpoint at this content block.

                    - `type: "ephemeral"`

                    - `ttl: optional "5m" or "1h"`

                      The time-to-live for the cache control breakpoint.

                      This may be one the following values:

                      - `5m`: 5 minutes
                      - `1h`: 1 hour

                      Defaults to `5m`. See [prompt caching pricing](https://platform.claude.com/docs/en/build-with-claude/prompt-caching?sdk=http) for details.

                      - `"5m"`

                      - `"1h"`

                  - `defer_loading: optional boolean`

                    If true, tool will not be included in initial system prompt. Only loaded when returned via tool_reference from tool search.

                  - `input_examples: optional array of map[unknown]`

                  - `strict: optional boolean`

                    When true, guarantees schema validation on tool names and inputs

                - `BetaToolBash20250124 object`

                  - `type: "bash_20250124"`

                  - `name: "bash"`

                    Name of the tool.

                    This is how the tool will be called by the model and in `tool_use` blocks.

                  - `allowed_callers: optional array of "direct" or "code_execution_20250825" or "code_execution_20260120" or "code_execution_20260521"`

                    - `"direct"`

                    - `"code_execution_20250825"`

                    - `"code_execution_20260120"`

                    - `"code_execution_20260521"`

                  - `cache_control: optional BetaCacheControlEphemeral or null`

                    Create a cache control breakpoint at this content block.

                  - `defer_loading: optional boolean`

                    If true, tool will not be included in initial system prompt. Only loaded when returned via tool_reference from tool search.

                  - `input_examples: optional array of map[unknown]`

                  - `strict: optional boolean`

                    When true, guarantees schema validation on tool names and inputs

                - `BetaCodeExecutionTool20250522 object`

                  - `type: "code_execution_20250522"`

                  - `name: "code_execution"`

                    Name of the tool.

                    This is how the tool will be called by the model and in `tool_use` blocks.

                  - `allowed_callers: optional array of "direct" or "code_execution_20250825" or "code_execution_20260120" or "code_execution_20260521"`

                    - `"direct"`

                    - `"code_execution_20250825"`

                    - `"code_execution_20260120"`

                    - `"code_execution_20260521"`

                  - `cache_control: optional BetaCacheControlEphemeral or null`

                    Create a cache control breakpoint at this content block.

                  - `defer_loading: optional boolean`

                    If true, tool will not be included in initial system prompt. Only loaded when returned via tool_reference from tool search.

                  - `strict: optional boolean`

                    When true, guarantees schema validation on tool names and inputs

                - `BetaCodeExecutionTool20250825 object`

                  - `type: "code_execution_20250825"`

                  - `name: "code_execution"`

                    Name of the tool.

                    This is how the tool will be called by the model and in `tool_use` blocks.

                  - `allowed_callers: optional array of "direct" or "code_execution_20250825" or "code_execution_20260120" or "code_execution_20260521"`

                    - `"direct"`

                    - `"code_execution_20250825"`

                    - `"code_execution_20260120"`

                    - `"code_execution_20260521"`

                  - `cache_control: optional BetaCacheControlEphemeral or null`

                    Create a cache control breakpoint at this content block.

                  - `defer_loading: optional boolean`

                    If true, tool will not be included in initial system prompt. Only loaded when returned via tool_reference from tool search.

                  - `strict: optional boolean`

                    When true, guarantees schema validation on tool names and inputs

                - `BetaCodeExecutionTool20260120 object`

                  A `tools` entry for the code execution tool, version `code_execution_20260120`. It adds REPL state persistence to version `code_execution_20250825`.

                  REPL state persistence applies with programmatic tool calling. With it, the Python interpreter state, such as variable bindings, persists across requests that reuse the container.

                  See the [code execution tool guide](https://platform.claude.com/docs/en/agents-and-tools/tool-use/code-execution-tool?sdk=http#tool-versions) to learn what each tool version adds.

                  - `type: "code_execution_20260120"`

                  - `name: "code_execution"`

                    Name of the tool.

                    This is how the tool will be called by the model and in `tool_use` blocks.

                  - `allowed_callers: optional array of "direct" or "code_execution_20250825" or "code_execution_20260120" or "code_execution_20260521"`

                    - `"direct"`

                    - `"code_execution_20250825"`

                    - `"code_execution_20260120"`

                    - `"code_execution_20260521"`

                  - `cache_control: optional BetaCacheControlEphemeral or null`

                    Create a cache control breakpoint at this content block.

                  - `defer_loading: optional boolean`

                    If true, tool will not be included in initial system prompt. Only loaded when returned via tool_reference from tool search.

                  - `strict: optional boolean`

                    When true, guarantees schema validation on tool names and inputs

                - `BetaCodeExecutionTool20260521 object`

                  Code execution tool with REPL state persistence.

                  - `type: "code_execution_20260521"`

                  - `name: "code_execution"`

                    Name of the tool.

                    This is how the tool will be called by the model and in `tool_use` blocks.

                  - `allowed_callers: optional array of "direct" or "code_execution_20250825" or "code_execution_20260120" or "code_execution_20260521"`

                    - `"direct"`

                    - `"code_execution_20250825"`

                    - `"code_execution_20260120"`

                    - `"code_execution_20260521"`

                  - `cache_control: optional BetaCacheControlEphemeral or null`

                    Create a cache control breakpoint at this content block.

                  - `defer_loading: optional boolean`

                    If true, tool will not be included in initial system prompt. Only loaded when returned via tool_reference from tool search.

                  - `strict: optional boolean`

                    When true, guarantees schema validation on tool names and inputs

                - `BetaBrowserToolset20260801 object`

                  The browser toolset: a single `tools[]` entry (carrying no
                  `name`) that declares the browser tool family. The model is served
                  the family's tool with any members disabled via `configs` removed
                  from its schema.

                  - `type: "browser_toolset_20260801"`

                  - `cache_control: optional BetaCacheControlEphemeral or null`

                    Create a cache control breakpoint at this content block.

                  - `configs: optional BetaBrowserToolsetConfigs or null`

                    Sparse per-member overrides, keyed by member name. Absent, null, and {} are equivalent; a member's defaults apply wherever its key is absent.

                    - `type: optional BetaBrowserTypeConfig or null`

                      `type`'s config overrides.

                      - `defer_loading: optional boolean or null`

                        Defer loading for this member. Must resolve to the same value on every enabled member of the toolset.

                      - `enabled: optional boolean or null`

                        Whether this member is offered to the model. Default is per member, per the toolset's documentation. A member whose enabled resolves false is withheld from the served schema.

                    - `close_tab: optional BetaBrowserCloseTabConfig or null`

                      `close_tab`'s config overrides.

                      - `defer_loading: optional boolean or null`

                        Defer loading for this member. Must resolve to the same value on every enabled member of the toolset.

                      - `enabled: optional boolean or null`

                        Whether this member is offered to the model. Default is per member, per the toolset's documentation. A member whose enabled resolves false is withheld from the served schema.

                    - `double_click: optional BetaBrowserDoubleClickConfig or null`

                      `double_click`'s config overrides.

                      - `defer_loading: optional boolean or null`

                        Defer loading for this member. Must resolve to the same value on every enabled member of the toolset.

                      - `enabled: optional boolean or null`

                        Whether this member is offered to the model. Default is per member, per the toolset's documentation. A member whose enabled resolves false is withheld from the served schema.

                    - `file_upload: optional BetaBrowserFileUploadConfig or null`

                      `file_upload`'s config overrides.

                      - `defer_loading: optional boolean or null`

                        Defer loading for this member. Must resolve to the same value on every enabled member of the toolset.

                      - `enabled: optional boolean or null`

                        Whether this member is offered to the model. Default is per member, per the toolset's documentation. A member whose enabled resolves false is withheld from the served schema.

                    - `find: optional BetaBrowserFindConfig or null`

                      `find`'s config overrides.

                      - `defer_loading: optional boolean or null`

                        Defer loading for this member. Must resolve to the same value on every enabled member of the toolset.

                      - `enabled: optional boolean or null`

                        Whether this member is offered to the model. Default is per member, per the toolset's documentation. A member whose enabled resolves false is withheld from the served schema.

                    - `form_input: optional BetaBrowserFormInputConfig or null`

                      `form_input`'s config overrides.

                      - `defer_loading: optional boolean or null`

                        Defer loading for this member. Must resolve to the same value on every enabled member of the toolset.

                      - `enabled: optional boolean or null`

                        Whether this member is offered to the model. Default is per member, per the toolset's documentation. A member whose enabled resolves false is withheld from the served schema.

                    - `get_page_text: optional BetaBrowserGetPageTextConfig or null`

                      `get_page_text`'s config overrides.

                      - `defer_loading: optional boolean or null`

                        Defer loading for this member. Must resolve to the same value on every enabled member of the toolset.

                      - `enabled: optional boolean or null`

                        Whether this member is offered to the model. Default is per member, per the toolset's documentation. A member whose enabled resolves false is withheld from the served schema.

                    - `hold_key: optional BetaBrowserHoldKeyConfig or null`

                      `hold_key`'s config overrides.

                      - `defer_loading: optional boolean or null`

                        Defer loading for this member. Must resolve to the same value on every enabled member of the toolset.

                      - `enabled: optional boolean or null`

                        Whether this member is offered to the model. Default is per member, per the toolset's documentation. A member whose enabled resolves false is withheld from the served schema.

                    - `hover: optional BetaBrowserHoverConfig or null`

                      `hover`'s config overrides.

                      - `defer_loading: optional boolean or null`

                        Defer loading for this member. Must resolve to the same value on every enabled member of the toolset.

                      - `enabled: optional boolean or null`

                        Whether this member is offered to the model. Default is per member, per the toolset's documentation. A member whose enabled resolves false is withheld from the served schema.

                    - `javascript_exec: optional BetaBrowserJavaScriptExecConfig or null`

                      `javascript_exec`'s config overrides.

                      - `defer_loading: optional boolean or null`

                        Defer loading for this member. Must resolve to the same value on every enabled member of the toolset.

                      - `enabled: optional boolean or null`

                        Whether this member is offered to the model. Default is per member, per the toolset's documentation. A member whose enabled resolves false is withheld from the served schema.

                    - `key: optional BetaBrowserKeyConfig or null`

                      `key`'s config overrides.

                      - `defer_loading: optional boolean or null`

                        Defer loading for this member. Must resolve to the same value on every enabled member of the toolset.

                      - `enabled: optional boolean or null`

                        Whether this member is offered to the model. Default is per member, per the toolset's documentation. A member whose enabled resolves false is withheld from the served schema.

                    - `left_click: optional BetaBrowserLeftClickConfig or null`

                      `left_click`'s config overrides.

                      - `defer_loading: optional boolean or null`

                        Defer loading for this member. Must resolve to the same value on every enabled member of the toolset.

                      - `enabled: optional boolean or null`

                        Whether this member is offered to the model. Default is per member, per the toolset's documentation. A member whose enabled resolves false is withheld from the served schema.

                    - `left_click_drag: optional BetaBrowserLeftClickDragConfig or null`

                      `left_click_drag`'s config overrides.

                      - `defer_loading: optional boolean or null`

                        Defer loading for this member. Must resolve to the same value on every enabled member of the toolset.

                      - `enabled: optional boolean or null`

                        Whether this member is offered to the model. Default is per member, per the toolset's documentation. A member whose enabled resolves false is withheld from the served schema.

                    - `left_mouse_down: optional BetaBrowserLeftMouseDownConfig or null`

                      `left_mouse_down`'s config overrides.

                      - `defer_loading: optional boolean or null`

                        Defer loading for this member. Must resolve to the same value on every enabled member of the toolset.

                      - `enabled: optional boolean or null`

                        Whether this member is offered to the model. Default is per member, per the toolset's documentation. A member whose enabled resolves false is withheld from the served schema.

                    - `left_mouse_up: optional BetaBrowserLeftMouseUpConfig or null`

                      `left_mouse_up`'s config overrides.

                      - `defer_loading: optional boolean or null`

                        Defer loading for this member. Must resolve to the same value on every enabled member of the toolset.

                      - `enabled: optional boolean or null`

                        Whether this member is offered to the model. Default is per member, per the toolset's documentation. A member whose enabled resolves false is withheld from the served schema.

                    - `list_tabs: optional BetaBrowserListTabsConfig or null`

                      `list_tabs`'s config overrides.

                      - `defer_loading: optional boolean or null`

                        Defer loading for this member. Must resolve to the same value on every enabled member of the toolset.

                      - `enabled: optional boolean or null`

                        Whether this member is offered to the model. Default is per member, per the toolset's documentation. A member whose enabled resolves false is withheld from the served schema.

                    - `middle_click: optional BetaBrowserMiddleClickConfig or null`

                      `middle_click`'s config overrides.

                      - `defer_loading: optional boolean or null`

                        Defer loading for this member. Must resolve to the same value on every enabled member of the toolset.

                      - `enabled: optional boolean or null`

                        Whether this member is offered to the model. Default is per member, per the toolset's documentation. A member whose enabled resolves false is withheld from the served schema.

                    - `mouse_move: optional BetaBrowserMouseMoveConfig or null`

                      `mouse_move`'s config overrides.

                      - `defer_loading: optional boolean or null`

                        Defer loading for this member. Must resolve to the same value on every enabled member of the toolset.

                      - `enabled: optional boolean or null`

                        Whether this member is offered to the model. Default is per member, per the toolset's documentation. A member whose enabled resolves false is withheld from the served schema.

                    - `navigate: optional BetaBrowserNavigateConfig or null`

                      `navigate`'s config overrides.

                      - `defer_loading: optional boolean or null`

                        Defer loading for this member. Must resolve to the same value on every enabled member of the toolset.

                      - `enabled: optional boolean or null`

                        Whether this member is offered to the model. Default is per member, per the toolset's documentation. A member whose enabled resolves false is withheld from the served schema.

                    - `new_tab: optional BetaBrowserNewTabConfig or null`

                      `new_tab`'s config overrides.

                      - `defer_loading: optional boolean or null`

                        Defer loading for this member. Must resolve to the same value on every enabled member of the toolset.

                      - `enabled: optional boolean or null`

                        Whether this member is offered to the model. Default is per member, per the toolset's documentation. A member whose enabled resolves false is withheld from the served schema.

                    - `read_console: optional BetaBrowserReadConsoleConfig or null`

                      `read_console`'s config overrides.

                      - `defer_loading: optional boolean or null`

                        Defer loading for this member. Must resolve to the same value on every enabled member of the toolset.

                      - `enabled: optional boolean or null`

                        Whether this member is offered to the model. Default is per member, per the toolset's documentation. A member whose enabled resolves false is withheld from the served schema.

                    - `read_network: optional BetaBrowserReadNetworkConfig or null`

                      `read_network`'s config overrides.

                      - `defer_loading: optional boolean or null`

                        Defer loading for this member. Must resolve to the same value on every enabled member of the toolset.

                      - `enabled: optional boolean or null`

                        Whether this member is offered to the model. Default is per member, per the toolset's documentation. A member whose enabled resolves false is withheld from the served schema.

                    - `read_page: optional BetaBrowserReadPageConfig or null`

                      `read_page`'s config overrides.

                      - `defer_loading: optional boolean or null`

                        Defer loading for this member. Must resolve to the same value on every enabled member of the toolset.

                      - `enabled: optional boolean or null`

                        Whether this member is offered to the model. Default is per member, per the toolset's documentation. A member whose enabled resolves false is withheld from the served schema.

                    - `right_click: optional BetaBrowserRightClickConfig or null`

                      `right_click`'s config overrides.

                      - `defer_loading: optional boolean or null`

                        Defer loading for this member. Must resolve to the same value on every enabled member of the toolset.

                      - `enabled: optional boolean or null`

                        Whether this member is offered to the model. Default is per member, per the toolset's documentation. A member whose enabled resolves false is withheld from the served schema.

                    - `screenshot: optional BetaBrowserScreenshotConfig or null`

                      `screenshot`'s config overrides.

                      - `defer_loading: optional boolean or null`

                        Defer loading for this member. Must resolve to the same value on every enabled member of the toolset.

                      - `enabled: optional boolean or null`

                        Whether this member is offered to the model. Default is per member, per the toolset's documentation. A member whose enabled resolves false is withheld from the served schema.

                    - `scroll: optional BetaBrowserScrollConfig or null`

                      `scroll`'s config overrides.

                      - `defer_loading: optional boolean or null`

                        Defer loading for this member. Must resolve to the same value on every enabled member of the toolset.

                      - `enabled: optional boolean or null`

                        Whether this member is offered to the model. Default is per member, per the toolset's documentation. A member whose enabled resolves false is withheld from the served schema.

                    - `scroll_to: optional BetaBrowserScrollToConfig or null`

                      `scroll_to`'s config overrides.

                      - `defer_loading: optional boolean or null`

                        Defer loading for this member. Must resolve to the same value on every enabled member of the toolset.

                      - `enabled: optional boolean or null`

                        Whether this member is offered to the model. Default is per member, per the toolset's documentation. A member whose enabled resolves false is withheld from the served schema.

                    - `switch_tab: optional BetaBrowserSwitchTabConfig or null`

                      `switch_tab`'s config overrides.

                      - `defer_loading: optional boolean or null`

                        Defer loading for this member. Must resolve to the same value on every enabled member of the toolset.

                      - `enabled: optional boolean or null`

                        Whether this member is offered to the model. Default is per member, per the toolset's documentation. A member whose enabled resolves false is withheld from the served schema.

                    - `triple_click: optional BetaBrowserTripleClickConfig or null`

                      `triple_click`'s config overrides.

                      - `defer_loading: optional boolean or null`

                        Defer loading for this member. Must resolve to the same value on every enabled member of the toolset.

                      - `enabled: optional boolean or null`

                        Whether this member is offered to the model. Default is per member, per the toolset's documentation. A member whose enabled resolves false is withheld from the served schema.

                    - `wait: optional BetaBrowserWaitConfig or null`

                      `wait`'s config overrides.

                      - `defer_loading: optional boolean or null`

                        Defer loading for this member. Must resolve to the same value on every enabled member of the toolset.

                      - `enabled: optional boolean or null`

                        Whether this member is offered to the model. Default is per member, per the toolset's documentation. A member whose enabled resolves false is withheld from the served schema.

                    - `zoom: optional BetaBrowserZoomConfig or null`

                      `zoom`'s config overrides.

                      - `defer_loading: optional boolean or null`

                        Defer loading for this member. Must resolve to the same value on every enabled member of the toolset.

                      - `enabled: optional boolean or null`

                        Whether this member is offered to the model. Default is per member, per the toolset's documentation. A member whose enabled resolves false is withheld from the served schema.

                - `BetaToolComputerUse20241022 object`

                  - `type: "computer_20241022"`

                  - `display_height_px: number`

                    The height of the display in pixels.

                    minimum: 1

                  - `display_width_px: number`

                    The width of the display in pixels.

                    minimum: 1

                  - `name: "computer"`

                    Name of the tool.

                    This is how the tool will be called by the model and in `tool_use` blocks.

                  - `allowed_callers: optional array of "direct" or "code_execution_20250825" or "code_execution_20260120" or "code_execution_20260521"`

                    - `"direct"`

                    - `"code_execution_20250825"`

                    - `"code_execution_20260120"`

                    - `"code_execution_20260521"`

                  - `cache_control: optional BetaCacheControlEphemeral or null`

                    Create a cache control breakpoint at this content block.

                  - `defer_loading: optional boolean`

                    If true, tool will not be included in initial system prompt. Only loaded when returned via tool_reference from tool search.

                  - `display_number: optional number or null`

                    The X11 display number (e.g. 0, 1) for the display.

                    minimum: 0

                  - `input_examples: optional array of map[unknown]`

                  - `strict: optional boolean`

                    When true, guarantees schema validation on tool names and inputs

                - `BetaMemoryTool20250818 object`

                  - `type: "memory_20250818"`

                  - `name: "memory"`

                    Name of the tool.

                    This is how the tool will be called by the model and in `tool_use` blocks.

                  - `allowed_callers: optional array of "direct" or "code_execution_20250825" or "code_execution_20260120" or "code_execution_20260521"`

                    - `"direct"`

                    - `"code_execution_20250825"`

                    - `"code_execution_20260120"`

                    - `"code_execution_20260521"`

                  - `cache_control: optional BetaCacheControlEphemeral or null`

                    Create a cache control breakpoint at this content block.

                  - `defer_loading: optional boolean`

                    If true, tool will not be included in initial system prompt. Only loaded when returned via tool_reference from tool search.

                  - `input_examples: optional array of map[unknown]`

                  - `strict: optional boolean`

                    When true, guarantees schema validation on tool names and inputs

                - `BetaToolComputerUse20250124 object`

                  - `type: "computer_20250124"`

                  - `display_height_px: number`

                    The height of the display in pixels.

                    minimum: 1

                  - `display_width_px: number`

                    The width of the display in pixels.

                    minimum: 1

                  - `name: "computer"`

                    Name of the tool.

                    This is how the tool will be called by the model and in `tool_use` blocks.

                  - `allowed_callers: optional array of "direct" or "code_execution_20250825" or "code_execution_20260120" or "code_execution_20260521"`

                    - `"direct"`

                    - `"code_execution_20250825"`

                    - `"code_execution_20260120"`

                    - `"code_execution_20260521"`

                  - `cache_control: optional BetaCacheControlEphemeral or null`

                    Create a cache control breakpoint at this content block.

                  - `defer_loading: optional boolean`

                    If true, tool will not be included in initial system prompt. Only loaded when returned via tool_reference from tool search.

                  - `display_number: optional number or null`

                    The X11 display number (e.g. 0, 1) for the display.

                    minimum: 0

                  - `input_examples: optional array of map[unknown]`

                  - `strict: optional boolean`

                    When true, guarantees schema validation on tool names and inputs

                - `BetaToolTextEditor20241022 object`

                  - `type: "text_editor_20241022"`

                  - `name: "str_replace_editor"`

                    Name of the tool.

                    This is how the tool will be called by the model and in `tool_use` blocks.

                  - `allowed_callers: optional array of "direct" or "code_execution_20250825" or "code_execution_20260120" or "code_execution_20260521"`

                    - `"direct"`

                    - `"code_execution_20250825"`

                    - `"code_execution_20260120"`

                    - `"code_execution_20260521"`

                  - `cache_control: optional BetaCacheControlEphemeral or null`

                    Create a cache control breakpoint at this content block.

                  - `defer_loading: optional boolean`

                    If true, tool will not be included in initial system prompt. Only loaded when returned via tool_reference from tool search.

                  - `input_examples: optional array of map[unknown]`

                  - `strict: optional boolean`

                    When true, guarantees schema validation on tool names and inputs

                - `BetaToolComputerUse20251124 object`

                  - `type: "computer_20251124"`

                  - `display_height_px: number`

                    The height of the display in pixels.

                    minimum: 1

                  - `display_width_px: number`

                    The width of the display in pixels.

                    minimum: 1

                  - `name: "computer"`

                    Name of the tool.

                    This is how the tool will be called by the model and in `tool_use` blocks.

                  - `allowed_callers: optional array of "direct" or "code_execution_20250825" or "code_execution_20260120" or "code_execution_20260521"`

                    - `"direct"`

                    - `"code_execution_20250825"`

                    - `"code_execution_20260120"`

                    - `"code_execution_20260521"`

                  - `cache_control: optional BetaCacheControlEphemeral or null`

                    Create a cache control breakpoint at this content block.

                  - `defer_loading: optional boolean`

                    If true, tool will not be included in initial system prompt. Only loaded when returned via tool_reference from tool search.

                  - `display_number: optional number or null`

                    The X11 display number (e.g. 0, 1) for the display.

                    minimum: 0

                  - `enable_zoom: optional boolean`

                    Whether to enable an action to take a zoomed-in screenshot of the screen.

                  - `input_examples: optional array of map[unknown]`

                  - `strict: optional boolean`

                    When true, guarantees schema validation on tool names and inputs

                - `BetaComputerToolset20260801 object`

                  The computer toolset: a single `tools[]` entry (carrying no
                  `name`) that declares the computer tool family. The model is
                  served the family's tool with any members disabled via `configs`
                  removed from its schema. Every member is enabled by default, zoom
                  included. The single-tool options `display_number` and
                  `enable_zoom` are not fields of a toolset entry — it carries only
                  `type`, `configs`, and `cache_control`; zoom is controlled
                  via `configs.zoom.enabled`.

                  - `type: "computer_toolset_20260801"`

                  - `cache_control: optional BetaCacheControlEphemeral or null`

                    Create a cache control breakpoint at this content block.

                  - `configs: optional BetaComputerToolsetConfigs or null`

                    Sparse per-member overrides, keyed by member name. Absent, null, and {} are equivalent; a member's defaults apply wherever its key is absent.

                    - `type: optional BetaComputerTypeConfig or null`

                      `type`'s config overrides.

                      - `defer_loading: optional boolean or null`

                        Defer loading for this member. Must resolve to the same value on every enabled member of the toolset.

                      - `enabled: optional boolean or null`

                        Whether this member is offered to the model. Default is per member, per the toolset's documentation. A member whose enabled resolves false is withheld from the served schema.

                    - `cursor_position: optional BetaComputerCursorPositionConfig or null`

                      `cursor_position`'s config overrides.

                      - `defer_loading: optional boolean or null`

                        Defer loading for this member. Must resolve to the same value on every enabled member of the toolset.

                      - `enabled: optional boolean or null`

                        Whether this member is offered to the model. Default is per member, per the toolset's documentation. A member whose enabled resolves false is withheld from the served schema.

                    - `double_click: optional BetaComputerDoubleClickConfig or null`

                      `double_click`'s config overrides.

                      - `defer_loading: optional boolean or null`

                        Defer loading for this member. Must resolve to the same value on every enabled member of the toolset.

                      - `enabled: optional boolean or null`

                        Whether this member is offered to the model. Default is per member, per the toolset's documentation. A member whose enabled resolves false is withheld from the served schema.

                    - `hold_key: optional BetaComputerHoldKeyConfig or null`

                      `hold_key`'s config overrides.

                      - `defer_loading: optional boolean or null`

                        Defer loading for this member. Must resolve to the same value on every enabled member of the toolset.

                      - `enabled: optional boolean or null`

                        Whether this member is offered to the model. Default is per member, per the toolset's documentation. A member whose enabled resolves false is withheld from the served schema.

                    - `key: optional BetaComputerKeyConfig or null`

                      `key`'s config overrides.

                      - `defer_loading: optional boolean or null`

                        Defer loading for this member. Must resolve to the same value on every enabled member of the toolset.

                      - `enabled: optional boolean or null`

                        Whether this member is offered to the model. Default is per member, per the toolset's documentation. A member whose enabled resolves false is withheld from the served schema.

                    - `left_click: optional BetaComputerLeftClickConfig or null`

                      `left_click`'s config overrides.

                      - `defer_loading: optional boolean or null`

                        Defer loading for this member. Must resolve to the same value on every enabled member of the toolset.

                      - `enabled: optional boolean or null`

                        Whether this member is offered to the model. Default is per member, per the toolset's documentation. A member whose enabled resolves false is withheld from the served schema.

                    - `left_click_drag: optional BetaComputerLeftClickDragConfig or null`

                      `left_click_drag`'s config overrides.

                      - `defer_loading: optional boolean or null`

                        Defer loading for this member. Must resolve to the same value on every enabled member of the toolset.

                      - `enabled: optional boolean or null`

                        Whether this member is offered to the model. Default is per member, per the toolset's documentation. A member whose enabled resolves false is withheld from the served schema.

                    - `left_mouse_down: optional BetaComputerLeftMouseDownConfig or null`

                      `left_mouse_down`'s config overrides.

                      - `defer_loading: optional boolean or null`

                        Defer loading for this member. Must resolve to the same value on every enabled member of the toolset.

                      - `enabled: optional boolean or null`

                        Whether this member is offered to the model. Default is per member, per the toolset's documentation. A member whose enabled resolves false is withheld from the served schema.

                    - `left_mouse_up: optional BetaComputerLeftMouseUpConfig or null`

                      `left_mouse_up`'s config overrides.

                      - `defer_loading: optional boolean or null`

                        Defer loading for this member. Must resolve to the same value on every enabled member of the toolset.

                      - `enabled: optional boolean or null`

                        Whether this member is offered to the model. Default is per member, per the toolset's documentation. A member whose enabled resolves false is withheld from the served schema.

                    - `middle_click: optional BetaComputerMiddleClickConfig or null`

                      `middle_click`'s config overrides.

                      - `defer_loading: optional boolean or null`

                        Defer loading for this member. Must resolve to the same value on every enabled member of the toolset.

                      - `enabled: optional boolean or null`

                        Whether this member is offered to the model. Default is per member, per the toolset's documentation. A member whose enabled resolves false is withheld from the served schema.

                    - `mouse_move: optional BetaComputerMouseMoveConfig or null`

                      `mouse_move`'s config overrides.

                      - `defer_loading: optional boolean or null`

                        Defer loading for this member. Must resolve to the same value on every enabled member of the toolset.

                      - `enabled: optional boolean or null`

                        Whether this member is offered to the model. Default is per member, per the toolset's documentation. A member whose enabled resolves false is withheld from the served schema.

                    - `right_click: optional BetaComputerRightClickConfig or null`

                      `right_click`'s config overrides.

                      - `defer_loading: optional boolean or null`

                        Defer loading for this member. Must resolve to the same value on every enabled member of the toolset.

                      - `enabled: optional boolean or null`

                        Whether this member is offered to the model. Default is per member, per the toolset's documentation. A member whose enabled resolves false is withheld from the served schema.

                    - `screenshot: optional BetaComputerScreenshotConfig or null`

                      `screenshot`'s config overrides.

                      - `defer_loading: optional boolean or null`

                        Defer loading for this member. Must resolve to the same value on every enabled member of the toolset.

                      - `enabled: optional boolean or null`

                        Whether this member is offered to the model. Default is per member, per the toolset's documentation. A member whose enabled resolves false is withheld from the served schema.

                    - `scroll: optional BetaComputerScrollConfig or null`

                      `scroll`'s config overrides.

                      - `defer_loading: optional boolean or null`

                        Defer loading for this member. Must resolve to the same value on every enabled member of the toolset.

                      - `enabled: optional boolean or null`

                        Whether this member is offered to the model. Default is per member, per the toolset's documentation. A member whose enabled resolves false is withheld from the served schema.

                    - `triple_click: optional BetaComputerTripleClickConfig or null`

                      `triple_click`'s config overrides.

                      - `defer_loading: optional boolean or null`

                        Defer loading for this member. Must resolve to the same value on every enabled member of the toolset.

                      - `enabled: optional boolean or null`

                        Whether this member is offered to the model. Default is per member, per the toolset's documentation. A member whose enabled resolves false is withheld from the served schema.

                    - `wait: optional BetaComputerWaitConfig or null`

                      `wait`'s config overrides.

                      - `defer_loading: optional boolean or null`

                        Defer loading for this member. Must resolve to the same value on every enabled member of the toolset.

                      - `enabled: optional boolean or null`

                        Whether this member is offered to the model. Default is per member, per the toolset's documentation. A member whose enabled resolves false is withheld from the served schema.

                    - `zoom: optional BetaComputerZoomConfig or null`

                      `zoom`'s config overrides.

                      - `defer_loading: optional boolean or null`

                        Defer loading for this member. Must resolve to the same value on every enabled member of the toolset.

                      - `enabled: optional boolean or null`

                        Whether this member is offered to the model. Default is per member, per the toolset's documentation. A member whose enabled resolves false is withheld from the served schema.

                - `BetaToolTextEditor20250124 object`

                  - `type: "text_editor_20250124"`

                  - `name: "str_replace_editor"`

                    Name of the tool.

                    This is how the tool will be called by the model and in `tool_use` blocks.

                  - `allowed_callers: optional array of "direct" or "code_execution_20250825" or "code_execution_20260120" or "code_execution_20260521"`

                    - `"direct"`

                    - `"code_execution_20250825"`

                    - `"code_execution_20260120"`

                    - `"code_execution_20260521"`

                  - `cache_control: optional BetaCacheControlEphemeral or null`

                    Create a cache control breakpoint at this content block.

                  - `defer_loading: optional boolean`

                    If true, tool will not be included in initial system prompt. Only loaded when returned via tool_reference from tool search.

                  - `input_examples: optional array of map[unknown]`

                  - `strict: optional boolean`

                    When true, guarantees schema validation on tool names and inputs

                - `BetaToolTextEditor20250429 object`

                  - `type: "text_editor_20250429"`

                  - `name: "str_replace_based_edit_tool"`

                    Name of the tool.

                    This is how the tool will be called by the model and in `tool_use` blocks.

                  - `allowed_callers: optional array of "direct" or "code_execution_20250825" or "code_execution_20260120" or "code_execution_20260521"`

                    - `"direct"`

                    - `"code_execution_20250825"`

                    - `"code_execution_20260120"`

                    - `"code_execution_20260521"`

                  - `cache_control: optional BetaCacheControlEphemeral or null`

                    Create a cache control breakpoint at this content block.

                  - `defer_loading: optional boolean`

                    If true, tool will not be included in initial system prompt. Only loaded when returned via tool_reference from tool search.

                  - `input_examples: optional array of map[unknown]`

                  - `strict: optional boolean`

                    When true, guarantees schema validation on tool names and inputs

                - `BetaToolTextEditor20250728 object`

                  - `type: "text_editor_20250728"`

                  - `name: "str_replace_based_edit_tool"`

                    Name of the tool.

                    This is how the tool will be called by the model and in `tool_use` blocks.

                  - `allowed_callers: optional array of "direct" or "code_execution_20250825" or "code_execution_20260120" or "code_execution_20260521"`

                    - `"direct"`

                    - `"code_execution_20250825"`

                    - `"code_execution_20260120"`

                    - `"code_execution_20260521"`

                  - `cache_control: optional BetaCacheControlEphemeral or null`

                    Create a cache control breakpoint at this content block.

                  - `defer_loading: optional boolean`

                    If true, tool will not be included in initial system prompt. Only loaded when returned via tool_reference from tool search.

                  - `input_examples: optional array of map[unknown]`

                  - `max_characters: optional number or null`

                    Maximum number of characters to display when viewing a file. If not specified, defaults to displaying the full file.

                    minimum: 1

                  - `strict: optional boolean`

                    When true, guarantees schema validation on tool names and inputs

                - `BetaWebSearchTool20250305 object`

                  - `type: "web_search_20250305"`

                  - `name: "web_search"`

                    Name of the tool.

                    This is how the tool will be called by the model and in `tool_use` blocks.

                  - `allowed_callers: optional array of "direct" or "code_execution_20250825" or "code_execution_20260120" or "code_execution_20260521"`

                    - `"direct"`

                    - `"code_execution_20250825"`

                    - `"code_execution_20260120"`

                    - `"code_execution_20260521"`

                  - `allowed_domains: optional array of string or null`

                    If provided, only these domains will be included in results. Cannot be used alongside `blocked_domains`.

                  - `blocked_domains: optional array of string or null`

                    If provided, these domains will never appear in results. Cannot be used alongside `allowed_domains`.

                  - `cache_control: optional BetaCacheControlEphemeral or null`

                    Create a cache control breakpoint at this content block.

                  - `defer_loading: optional boolean`

                    If true, tool will not be included in initial system prompt. Only loaded when returned via tool_reference from tool search.

                  - `max_uses: optional number or null`

                    Maximum number of times the tool can be used in the API request.

                    minimum: 1

                  - `strict: optional boolean`

                    When true, guarantees schema validation on tool names and inputs

                  - `user_location: optional BetaUserLocation or null`

                    Parameters for the user's location. Used to provide more relevant search results.

                    - `type: "approximate"`

                    - `city: optional string or null`

                      The city of the user.

                      minLength: 1, maxLength: 255

                    - `country: optional string or null`

                      The two letter [ISO country code](https://en.wikipedia.org/wiki/ISO_3166-1_alpha-2) of the user.

                      minLength: 2, maxLength: 2

                    - `region: optional string or null`

                      The region of the user.

                      minLength: 1, maxLength: 255

                    - `timezone: optional string or null`

                      The [IANA timezone](https://nodatime.org/TimeZones) of the user.

                      minLength: 1, maxLength: 255

                - `BetaWebFetchTool20250910 object`

                  - `type: "web_fetch_20250910"`

                  - `name: "web_fetch"`

                    Name of the tool.

                    This is how the tool will be called by the model and in `tool_use` blocks.

                  - `allowed_callers: optional array of "direct" or "code_execution_20250825" or "code_execution_20260120" or "code_execution_20260521"`

                    - `"direct"`

                    - `"code_execution_20250825"`

                    - `"code_execution_20260120"`

                    - `"code_execution_20260521"`

                  - `allowed_domains: optional array of string or null`

                    List of domains to allow fetching from

                  - `blocked_domains: optional array of string or null`

                    List of domains to block fetching from

                  - `cache_control: optional BetaCacheControlEphemeral or null`

                    Create a cache control breakpoint at this content block.

                  - `citations: optional BetaCitationsConfigParam or null`

                    Citations configuration for fetched documents. Citations are disabled by default.

                    - `enabled: optional boolean`

                  - `defer_loading: optional boolean`

                    If true, tool will not be included in initial system prompt. Only loaded when returned via tool_reference from tool search.

                  - `max_content_tokens: optional number or null`

                    Maximum number of tokens used by including web page text content in the context. The limit is approximate and does not apply to binary content such as PDFs.

                    minimum: 1

                  - `max_uses: optional number or null`

                    Maximum number of times the tool can be used in the API request.

                    minimum: 1

                  - `strict: optional boolean`

                    When true, guarantees schema validation on tool names and inputs

                  - `url_sources: optional BetaWebFetchURLSources or null`

                    Which sources contribute to the set of URLs the tool may fetch. Omitted means every source.

                    - `client_tool_results: optional BetaWebFetchURLSourceAll or BetaWebFetchURLSourceNone or BetaWebFetchURLSourceOnly or BetaWebFetchURLSourceExcept`

                      Which client tools' results contribute fetchable URLs: "all", "none", or an only or except list of client tool names from tools[].

                      - `BetaWebFetchURLSourceAll object`

                        The `url_sources` variant under which a source contributes in
                        full: every result of the tool filter's source, or all user input.

                        - `type: "all"`

                      - `BetaWebFetchURLSourceNone object`

                        The `url_sources` variant under which a source contributes nothing:
                        no result of the tool filter's source, or no user input.

                        - `type: "none"`

                      - `BetaWebFetchURLSourceOnly object`

                        The tool filter variant under which only the named tools' results
                        contribute.

                        - `type: "only"`

                        - `tools: array of BetaWebFetchURLSourceToolReference`

                          - `type: "tool_reference"`

                          - `name: string`

                      - `BetaWebFetchURLSourceExcept object`

                        The tool filter variant under which every result but the named
                        tools' contributes.

                        - `type: "except"`

                        - `tools: array of BetaWebFetchURLSourceToolReference`

                          - `type: "tool_reference"`

                          - `name: string`

                    - `server_tool_results: optional BetaWebFetchURLSourceAll or BetaWebFetchURLSourceNone or BetaWebFetchURLSourceOnly or BetaWebFetchURLSourceExcept`

                      Which server tools' results contribute fetchable URLs: "all", "none", or an only or except list of server tool names from tools[]; only web_search and web_fetch results ever contribute.

                      - `BetaWebFetchURLSourceAll object`

                        The `url_sources` variant under which a source contributes in
                        full: every result of the tool filter's source, or all user input.

                      - `BetaWebFetchURLSourceNone object`

                        The `url_sources` variant under which a source contributes nothing:
                        no result of the tool filter's source, or no user input.

                      - `BetaWebFetchURLSourceOnly object`

                        The tool filter variant under which only the named tools' results
                        contribute.

                      - `BetaWebFetchURLSourceExcept object`

                        The tool filter variant under which every result but the named
                        tools' contributes.

                    - `user_input: optional BetaWebFetchURLSourceAll or BetaWebFetchURLSourceNone`

                      Whether URLs in user messages are fetchable: "all" or "none".

                      - `BetaWebFetchURLSourceAll object`

                        The `url_sources` variant under which a source contributes in
                        full: every result of the tool filter's source, or all user input.

                      - `BetaWebFetchURLSourceNone object`

                        The `url_sources` variant under which a source contributes nothing:
                        no result of the tool filter's source, or no user input.

                - `BetaWebSearchTool20260209 object`

                  - `type: "web_search_20260209"`

                  - `name: "web_search"`

                    Name of the tool.

                    This is how the tool will be called by the model and in `tool_use` blocks.

                  - `allowed_callers: optional array of "direct" or "code_execution_20250825" or "code_execution_20260120" or "code_execution_20260521"`

                    - `"direct"`

                    - `"code_execution_20250825"`

                    - `"code_execution_20260120"`

                    - `"code_execution_20260521"`

                  - `allowed_domains: optional array of string or null`

                    If provided, only these domains will be included in results. Cannot be used alongside `blocked_domains`.

                  - `blocked_domains: optional array of string or null`

                    If provided, these domains will never appear in results. Cannot be used alongside `allowed_domains`.

                  - `cache_control: optional BetaCacheControlEphemeral or null`

                    Create a cache control breakpoint at this content block.

                  - `defer_loading: optional boolean`

                    If true, tool will not be included in initial system prompt. Only loaded when returned via tool_reference from tool search.

                  - `max_uses: optional number or null`

                    Maximum number of times the tool can be used in the API request.

                    minimum: 1

                  - `strict: optional boolean`

                    When true, guarantees schema validation on tool names and inputs

                  - `user_location: optional BetaUserLocation or null`

                    Parameters for the user's location. Used to provide more relevant search results.

                - `BetaWebFetchTool20260209 object`

                  - `type: "web_fetch_20260209"`

                  - `name: "web_fetch"`

                    Name of the tool.

                    This is how the tool will be called by the model and in `tool_use` blocks.

                  - `allowed_callers: optional array of "direct" or "code_execution_20250825" or "code_execution_20260120" or "code_execution_20260521"`

                    - `"direct"`

                    - `"code_execution_20250825"`

                    - `"code_execution_20260120"`

                    - `"code_execution_20260521"`

                  - `allowed_domains: optional array of string or null`

                    List of domains to allow fetching from

                  - `blocked_domains: optional array of string or null`

                    List of domains to block fetching from

                  - `cache_control: optional BetaCacheControlEphemeral or null`

                    Create a cache control breakpoint at this content block.

                  - `citations: optional BetaCitationsConfigParam or null`

                    Citations configuration for fetched documents. Citations are disabled by default.

                  - `defer_loading: optional boolean`

                    If true, tool will not be included in initial system prompt. Only loaded when returned via tool_reference from tool search.

                  - `max_content_tokens: optional number or null`

                    Maximum number of tokens used by including web page text content in the context. The limit is approximate and does not apply to binary content such as PDFs.

                    minimum: 1

                  - `max_uses: optional number or null`

                    Maximum number of times the tool can be used in the API request.

                    minimum: 1

                  - `strict: optional boolean`

                    When true, guarantees schema validation on tool names and inputs

                  - `url_sources: optional BetaWebFetchURLSources or null`

                    Which sources contribute to the set of URLs the tool may fetch. Omitted means every source.

                - `BetaWebFetchTool20260309 object`

                  Web fetch tool with use_cache parameter for bypassing cached content.

                  - `type: "web_fetch_20260309"`

                  - `name: "web_fetch"`

                    Name of the tool.

                    This is how the tool will be called by the model and in `tool_use` blocks.

                  - `allowed_callers: optional array of "direct" or "code_execution_20250825" or "code_execution_20260120" or "code_execution_20260521"`

                    - `"direct"`

                    - `"code_execution_20250825"`

                    - `"code_execution_20260120"`

                    - `"code_execution_20260521"`

                  - `allowed_domains: optional array of string or null`

                    List of domains to allow fetching from

                  - `blocked_domains: optional array of string or null`

                    List of domains to block fetching from

                  - `cache_control: optional BetaCacheControlEphemeral or null`

                    Create a cache control breakpoint at this content block.

                  - `citations: optional BetaCitationsConfigParam or null`

                    Citations configuration for fetched documents. Citations are disabled by default.

                  - `defer_loading: optional boolean`

                    If true, tool will not be included in initial system prompt. Only loaded when returned via tool_reference from tool search.

                  - `max_content_tokens: optional number or null`

                    Maximum number of tokens used by including web page text content in the context. The limit is approximate and does not apply to binary content such as PDFs.

                    minimum: 1

                  - `max_uses: optional number or null`

                    Maximum number of times the tool can be used in the API request.

                    minimum: 1

                  - `strict: optional boolean`

                    When true, guarantees schema validation on tool names and inputs

                  - `url_sources: optional BetaWebFetchURLSources or null`

                    Which sources contribute to the set of URLs the tool may fetch. Omitted means every source.

                  - `use_cache: optional boolean`

                    Whether to use cached content. Set to false to bypass the cache and fetch fresh content. Only set to false when the user explicitly requests fresh content or when fetching rapidly-changing sources.

                - `BetaWebSearchTool20260318 object`

                  - `type: "web_search_20260318"`

                  - `name: "web_search"`

                    Name of the tool.

                    This is how the tool will be called by the model and in `tool_use` blocks.

                  - `allowed_callers: optional array of "direct" or "code_execution_20250825" or "code_execution_20260120" or "code_execution_20260521"`

                    - `"direct"`

                    - `"code_execution_20250825"`

                    - `"code_execution_20260120"`

                    - `"code_execution_20260521"`

                  - `allowed_domains: optional array of string or null`

                    If provided, only these domains will be included in results. Cannot be used alongside `blocked_domains`.

                  - `blocked_domains: optional array of string or null`

                    If provided, these domains will never appear in results. Cannot be used alongside `allowed_domains`.

                  - `cache_control: optional BetaCacheControlEphemeral or null`

                    Create a cache control breakpoint at this content block.

                  - `defer_loading: optional boolean`

                    If true, tool will not be included in initial system prompt. Only loaded when returned via tool_reference from tool search.

                  - `max_uses: optional number or null`

                    Maximum number of times the tool can be used in the API request.

                    minimum: 1

                  - `response_inclusion: optional "full" or "excluded"`

                    How this tool's result blocks appear in the API response when the result was consumed by a completed code_execution call in the same turn. 'full' returns the complete content (default). 'excluded' drops the nested server_tool_use and result block pair entirely. Results from direct calls, or from code_execution calls that paused before completing, are always returned in full so they can be sent back on the next turn.

                    - `"full"`

                    - `"excluded"`

                  - `strict: optional boolean`

                    When true, guarantees schema validation on tool names and inputs

                  - `user_location: optional BetaUserLocation or null`

                    Parameters for the user's location. Used to provide more relevant search results.

                - `BetaWebFetchTool20260318 object`

                  - `type: "web_fetch_20260318"`

                  - `name: "web_fetch"`

                    Name of the tool.

                    This is how the tool will be called by the model and in `tool_use` blocks.

                  - `allowed_callers: optional array of "direct" or "code_execution_20250825" or "code_execution_20260120" or "code_execution_20260521"`

                    - `"direct"`

                    - `"code_execution_20250825"`

                    - `"code_execution_20260120"`

                    - `"code_execution_20260521"`

                  - `allowed_domains: optional array of string or null`

                    List of domains to allow fetching from

                  - `blocked_domains: optional array of string or null`

                    List of domains to block fetching from

                  - `cache_control: optional BetaCacheControlEphemeral or null`

                    Create a cache control breakpoint at this content block.

                  - `citations: optional BetaCitationsConfigParam or null`

                    Citations configuration for fetched documents. Citations are disabled by default.

                  - `defer_loading: optional boolean`

                    If true, tool will not be included in initial system prompt. Only loaded when returned via tool_reference from tool search.

                  - `max_content_tokens: optional number or null`

                    Maximum number of tokens used by including web page text content in the context. The limit is approximate and does not apply to binary content such as PDFs.

                    minimum: 1

                  - `max_uses: optional number or null`

                    Maximum number of times the tool can be used in the API request.

                    minimum: 1

                  - `response_inclusion: optional "full" or "excluded"`

                    How this tool's result blocks appear in the API response when the result was consumed by a completed code_execution call in the same turn. 'full' returns the complete content (default). 'excluded' drops the nested server_tool_use and result block pair entirely. Results from direct calls, or from code_execution calls that paused before completing, are always returned in full so they can be sent back on the next turn.

                    - `"full"`

                    - `"excluded"`

                  - `strict: optional boolean`

                    When true, guarantees schema validation on tool names and inputs

                  - `url_sources: optional BetaWebFetchURLSources or null`

                    Which sources contribute to the set of URLs the tool may fetch. Omitted means every source.

                  - `use_cache: optional boolean`

                    Whether to use cached content. Set to false to bypass the cache and fetch fresh content. Only set to false when the user explicitly requests fresh content or when fetching rapidly-changing sources.

                - `BetaAdvisorTool20260301 object`

                  - `type: "advisor_20260301"`

                  - `model: Model`

                    The model that will complete your prompt.

                    See [models](https://docs.anthropic.com/en/docs/models-overview) for additional details and options.

                    - `"claude-opus-5-6"`

                      Powerful intelligence for coding, knowledge work, and long-running agents

                    - `"claude-sonnet-5-6"`

                      Efficient model for coding and agents

                    - `"claude-fable-5-2"`

                      Built for the most ambitious work in coding, enterprise workflows, and the sciences

                    - `"claude-mythos-5-2"`

                      Built for the most demanding cybersecurity and life sciences research, available through verification programs

                    - `"claude-haiku-5-5"`

                      Fastest model for high-volume, real-time tasks

                    - `"claude-sonnet-5-5"`

                      Efficient model for coding and agents

                    - `"claude-fable-5-1"`

                      Frontier intelligence for ambitious tasks across coding, scientific discovery, and enterprise workflows

                    - `"claude-opus-5-5"`

                      Powerful intelligence for coding, knowledge work, and long-running agents

                    - `"claude-mythos-5-1"`

                      Our most capable model for cybersecurity and biology research, available through trusted access programs

                    - `"claude-sonnet-5"`

                      Efficient model for coding and agents

                    - `"claude-fable-5"`

                      Next generation of intelligence for the hardest knowledge work and coding problems

                    - `"claude-mythos-5"`

                      Most capable model for cybersecurity and biology research

                    - `"claude-opus-5"`

                      Powerful intelligence for long-running agents and coding

                    - `"claude-opus-4-8"`

                      Powerful intelligence for long-running agents and coding

                    - `"claude-opus-4-7"`

                      Powerful intelligence for long-running agents and coding

                    - `"claude-opus-4-6"`

                      Powerful intelligence for long-running agents and coding

                    - `"claude-sonnet-4-6"`

                      Best combination of speed and intelligence

                    - `"claude-haiku-4-5"`

                    - `"claude-haiku-4-5-20251001"`

                    - `"claude-opus-4-5"`

                      **Deprecated**: Will reach end-of-life on January 22, 2027. Please migrate to claude-opus-5-5. Visit https://docs.anthropic.com/en/docs/resources/model-deprecations for more information.

                      Powerful intelligence for long-running agents and coding

                    - `"claude-opus-4-5-20251101"`

                      **Deprecated**: Will reach end-of-life on January 22, 2027. Please migrate to claude-opus-5-5. Visit https://docs.anthropic.com/en/docs/resources/model-deprecations for more information.

                      Powerful intelligence for long-running agents and coding

                    - `string`

                  - `name: "advisor"`

                    Name of the tool.

                    This is how the tool will be called by the model and in `tool_use` blocks.

                  - `allowed_callers: optional array of "direct" or "code_execution_20250825" or "code_execution_20260120" or "code_execution_20260521"`

                    - `"direct"`

                    - `"code_execution_20250825"`

                    - `"code_execution_20260120"`

                    - `"code_execution_20260521"`

                  - `cache_control: optional BetaCacheControlEphemeral or null`

                    Create a cache control breakpoint at this content block.

                  - `caching: optional BetaCacheControlEphemeral or null`

                    Caching for the advisor's own prompt. When set, each advisor call writes a cache entry at the given TTL so subsequent calls in the same conversation read the stable prefix. When omitted, the advisor prompt is not cached.

                  - `defer_loading: optional boolean`

                    If true, tool will not be included in initial system prompt. Only loaded when returned via tool_reference from tool search.

                  - `max_tokens: optional number or null`

                    Bounds the advisor's total output (thinking + text) per call. When the advisor hits this cap, the returned advisor_result or advisor_redacted_result block carries stop_reason='max_tokens', and a truncation note is appended to the advice text the worker model sees (inside the encrypted blob in redacted mode). When set, the API also passes the advisor its remaining-token budget, so the advisor shapes its output toward the cap. When omitted, the advisor model's default output cap applies and the API doesn't pass a budget.

                    minimum: 1024

                  - `max_uses: optional number or null`

                    Maximum number of times the tool can be used in the API request.

                    minimum: 1

                  - `strict: optional boolean`

                    When true, guarantees schema validation on tool names and inputs

                - `BetaToolSearchToolBM25_20251119 object`

                  - `type: "tool_search_tool_bm25_20251119" or "tool_search_tool_bm25"`

                    - `"tool_search_tool_bm25_20251119"`

                    - `"tool_search_tool_bm25"`

                  - `name: "tool_search_tool_bm25"`

                    Name of the tool.

                    This is how the tool will be called by the model and in `tool_use` blocks.

                  - `allowed_callers: optional array of "direct" or "code_execution_20250825" or "code_execution_20260120" or "code_execution_20260521"`

                    - `"direct"`

                    - `"code_execution_20250825"`

                    - `"code_execution_20260120"`

                    - `"code_execution_20260521"`

                  - `cache_control: optional BetaCacheControlEphemeral or null`

                    Create a cache control breakpoint at this content block.

                  - `defer_loading: optional boolean`

                    If true, tool will not be included in initial system prompt. Only loaded when returned via tool_reference from tool search.

                  - `strict: optional boolean`

                    When true, guarantees schema validation on tool names and inputs

                - `BetaToolSearchToolRegex20251119 object`

                  - `type: "tool_search_tool_regex_20251119" or "tool_search_tool_regex"`

                    - `"tool_search_tool_regex_20251119"`

                    - `"tool_search_tool_regex"`

                  - `name: "tool_search_tool_regex"`

                    Name of the tool.

                    This is how the tool will be called by the model and in `tool_use` blocks.

                  - `allowed_callers: optional array of "direct" or "code_execution_20250825" or "code_execution_20260120" or "code_execution_20260521"`

                    - `"direct"`

                    - `"code_execution_20250825"`

                    - `"code_execution_20260120"`

                    - `"code_execution_20260521"`

                  - `cache_control: optional BetaCacheControlEphemeral or null`

                    Create a cache control breakpoint at this content block.

                  - `defer_loading: optional boolean`

                    If true, tool will not be included in initial system prompt. Only loaded when returned via tool_reference from tool search.

                  - `strict: optional boolean`

                    When true, guarantees schema validation on tool names and inputs

                - `BetaMCPToolset object`

                  Configuration for a group of tools from an MCP server.

                  Allows configuring enabled status and defer_loading for all tools
                  from an MCP server, with optional per-tool overrides.

                  - `type: "mcp_toolset"`

                  - `mcp_server_name: string`

                    Name of the MCP server to configure tools for

                    minLength: 1, maxLength: 255

                  - `cache_control: optional BetaCacheControlEphemeral or null`

                    Create a cache control breakpoint at this content block.

                  - `configs: optional map[BetaMCPToolConfig] or null`

                    Configuration overrides for specific tools, keyed by tool name

                    - `defer_loading: optional boolean`

                    - `enabled: optional boolean`

                  - `default_config: optional BetaMCPToolDefaultConfig`

                    Default configuration applied to all tools from this server

                    - `defer_loading: optional boolean`

                    - `enabled: optional boolean`

                  - `tools: optional array of BetaMCPToolParam or null`

                    The server's tool listing, pinned: when present, the server is not asked for its tools before sampling and exactly these entries, with `default_config` and `configs` applied, are the toolset's tools. Copy it from the `mcp_tool_listing` block of an earlier response.

                    - `input_schema: map[unknown]`

                      The tool's input schema as the MCP server lists it, verbatim.

                    - `name: string`

                      The tool's name as the MCP server lists it (not prefixed with the server name).

                      minLength: 1

                    - `description: optional string or null`

                      The tool's description as the MCP server lists it.

                - `BetaWaitTool20261101 object`

                  The tool that the model calls when it has nothing to do until a running
                  tool call has a result.

                  Declare it from the first request of a conversation, so that `tools` does not
                  change midway. A request must declare it once `messages` holds a `tool_result`
                  whose `status` is `running`, or a later result for the same call.

                  The API does not wait. After a `wait` call, send your next request when a
                  result is ready, or when any `timeout_seconds` in the `wait` call's input or
                  your `max_wait_seconds` has passed. In that request, answer the `wait` call
                  with a `tool_result` of its own, and send each ready result as a `tool_result`
                  with the `tool_use_id` of the call that it belongs to.

                  - `type: "wait_20261101"`

                  - `name: "wait"`

                    Name of the tool.

                    This is how the tool will be called by the model and in `tool_use` blocks.

                  - `cache_control: optional BetaCacheControlEphemeral or null`

                    Create a cache control breakpoint at this content block.

                  - `max_wait_seconds: optional number`

                    The longest that one wait may last, in seconds. The model is told this limit. The API does not enforce it, so your code must end the wait.

                    minimum: 1, maximum: 86400

        - `BetaResponseToolRemovalBlock object`

          An entry of a `compaction` block's `tool_changes`: a tool of the
          request's `tools` (or an MCP tool or toolset) that the compacted range
          withdrew. Send it back unchanged.

          - `type: "tool_removal"`

            default: tool_removal

          - `tool: BetaResponseToolChangeToolReference or BetaResponseToolChangeMCPToolReference or BetaResponseToolChangeMCPToolsetReference`

            A reference to the withdrawn `tools` entry, MCP tool or MCP toolset.

            - `BetaResponseToolChangeToolReference object`

              Reference to a single tool, by the name the model uses to call it, as
              a `compaction` block's `tool_changes` entry reports it: a tool
              declared in `tools` or defined by an earlier `tool_addition` block.
              Send it back unchanged with the block.

            - `BetaResponseToolChangeMCPToolReference object`

              Reference to a single MCP tool, by its server and its name on that
              server, as a `compaction` block's `tool_changes` entry reports it.
              Send it back unchanged with the block.

            - `BetaResponseToolChangeMCPToolsetReference object`

              Reference to every tool in the named MCP server's toolset, as a
              `compaction` block's `tool_changes` entry reports it. Send it back
              unchanged with the block.

    - `BetaFallbackBlock object`

      Marks the point in `content` where one model's output gives way to the next.

      One block appears per hop where a preceding model actually ran this turn and
      declined. A turn where no preceding model ran and declined has no such
      boundary and carries no block — the signal for whether a fallback model
      served the response is the presence of a `fallback_message` entry in
      `usage.iterations`, not this block.

      The block is treated like a server-tool content block for streaming: it
      arrives via the standard `content_block_start` / `content_block_stop`
      pair and carries no deltas.

      - `type: "fallback"`

        default: fallback

      - `from: BetaFallbackInfo`

        The model whose output ends at this point — the model that declined at this hop. When the declining hop is the requested model, its `model` echoes the top-level `model` string the caller sent (alias or canonical); when the declining hop is a fallback model, its `model` is that model's canonical id.

        - `model: Model`

          The model that will complete your prompt.

          See [models](https://docs.anthropic.com/en/docs/models-overview) for additional details and options.

      - `to: BetaFallbackInfo`

        The fallback model producing the content that follows this block. Its `model` is always the canonical id.

      - `trigger: BetaFallbackRefusalTrigger`

        What caused the `from` model to hand over at this hop.

        - `type: "refusal"`

          default: refusal

        - `category: "cyber" or "bio" or "frontier_llm" or 3 more or null`

          The policy category that triggered the `from` model's refusal at this hop. `null` when the refusal doesn't map to a named category. Same vocabulary as `stop_details.category`.

          - `"cyber"`

            The request could enable cyber harm, such as malware or exploit development. Benign cybersecurity work can also trigger this category.

          - `"bio"`

            The request could enable biological harm, such as dangerous lab methods. Beneficial life sciences work can also trigger this category.

          - `"frontier_llm"`

            The request may involve work that could speed up frontier AI development. Adjacent AI research work can also trigger this category.

          - `"reasoning_extraction"`

            The request asks the model to reproduce its internal reasoning in the response text. To get reasoning in a structured form instead, use [adaptive thinking](https://platform.claude.com/docs/en/build-with-claude/adaptive-thinking?sdk=http).

          - `"general_harms"`

            The request could be related to an area that was determined as harmful. Benign work might sometimes trigger this category.

          - `"cryptanalysis"`

            The request could help with research aimed at breaking widely used cryptography deployed in real-world systems, including legacy or deprecated schemes, or at solving the math problems that this cryptography relies on. Benign math and cybersecurity work can also trigger this category.

    - `BetaMCPToolListingBlock object`

      The tool listing the server fetched from an MCP server while producing
      this response. Send the assistant message back unchanged, this block
      included, so later requests use this listing instead of asking the MCP
      server again.

      - `type: "mcp_tool_listing"`

        default: mcp_tool_listing

      - `mcp_server_name: string`

      - `tools: array of BetaMCPTool`

        - `input_schema: map[unknown]`

        - `name: string`

        - `description: optional string`

  - `context_management: BetaContextManagementResponse or null`

    Context management response.

    Information about context management strategies applied during the request.

    - `applied_edits: array of BetaClearToolUses20250919EditResponse or BetaClearThinking20251015EditResponse`

      List of context management edits that were applied.

      - `BetaClearToolUses20250919EditResponse object`

        - `type: "clear_tool_uses_20250919"`

          The type of context management edit applied.

          default: clear_tool_uses_20250919

        - `cleared_input_tokens: number`

          Number of input tokens cleared by this edit.

          minimum: 0

        - `cleared_tool_uses: number`

          Number of tool uses that were cleared.

          minimum: 0

      - `BetaClearThinking20251015EditResponse object`

        - `type: "clear_thinking_20251015"`

          The type of context management edit applied.

          default: clear_thinking_20251015

        - `cleared_input_tokens: number`

          Number of input tokens cleared by this edit.

          minimum: 0

        - `cleared_thinking_turns: number`

          Number of thinking turns that were cleared.

          minimum: 0

  - `diagnostics: BetaDiagnostics or null`

    Request-level diagnostics. `null` when the request did not supply `diagnostics`, or when it did and no prompt-cache divergence was detected.

    - `cache_miss_reason: BetaCacheMissReason or null`

      Explains why the prompt cache could not fully reuse the prefix from the request identified by `diagnostics.previous_message_id`. `null` means diagnosis is still pending — the response was serialized before the background comparison completed.

      - `BetaCacheMissModelChanged object`

        A `cache_miss_reason` for a request whose `model` or `speed` differs from the previous request's.

        See the [cache diagnostics guide](https://platform.claude.com/docs/en/build-with-claude/cache-diagnostics?sdk=http#cache-miss-reason-types) to learn what to change for each reason.

        - `type: "model_changed"`

          default: model_changed

        - `cache_missed_input_tokens: number`

          Approximate number of input tokens that would have been read from cache had the prefix matched the previous request.

      - `BetaCacheMissSystemChanged object`

        A `cache_miss_reason` for a request whose `system` differs from the previous request's.

        See the [cache diagnostics guide](https://platform.claude.com/docs/en/build-with-claude/cache-diagnostics?sdk=http#cache-miss-reason-types) to learn what to change for each reason.

        - `type: "system_changed"`

          default: system_changed

        - `cache_missed_input_tokens: number`

          Approximate number of input tokens that would have been read from cache had the prefix matched the previous request.

      - `BetaCacheMissToolsChanged object`

        A `cache_miss_reason` for a request whose `tools` differ from the previous request's, for example because tools were added, removed, or reordered.

        See the [cache diagnostics guide](https://platform.claude.com/docs/en/build-with-claude/cache-diagnostics?sdk=http#cache-miss-reason-types) to learn what to change for each reason.

        - `type: "tools_changed"`

          default: tools_changed

        - `cache_missed_input_tokens: number`

          Approximate number of input tokens that would have been read from cache had the prefix matched the previous request.

      - `BetaCacheMissMessagesChanged object`

        A `cache_miss_reason` for a request whose `messages` differ from the previous request's in an earlier entry, instead of only having entries appended. The `model`, `system`, and `tools` match.

        See the [cache diagnostics guide](https://platform.claude.com/docs/en/build-with-claude/cache-diagnostics?sdk=http#cache-miss-reason-types) to learn what to change for each reason.

        - `type: "messages_changed"`

          default: messages_changed

        - `cache_missed_input_tokens: number`

          Approximate number of input tokens that would have been read from cache had the prefix matched the previous request.

      - `BetaCacheMissPreviousMessageNotFound object`

        A `cache_miss_reason` for when the API doesn't have a stored record of the request that `diagnostics.previous_message_id` references.

        This doesn't mean that this request changed.

        See the [cache diagnostics guide](https://platform.claude.com/docs/en/build-with-claude/cache-diagnostics?sdk=http#cache-miss-reason-types) to learn what to change for each reason.

        - `type: "previous_message_not_found"`

          default: previous_message_not_found

      - `BetaCacheMissUnavailable object`

        A `cache_miss_reason` for when the API can't give a diagnosis. The request itself was processed normally.

        This includes a request whose `model`, `system`, and `tools` match the previous request's but whose other prompt-affecting parameters, such as `thinking` or `tool_choice`, differ.

        See the [cache diagnostics guide](https://platform.claude.com/docs/en/build-with-claude/cache-diagnostics?sdk=http#cache-miss-reason-types) to learn what to change for each reason.

        - `type: "unavailable"`

          default: unavailable

  - `model: Model`

    The model that will complete your prompt.

    See [models](https://docs.anthropic.com/en/docs/models-overview) for additional details and options.

  - `role: "assistant"`

    Conversational role of the generated message.

    This will always be `"assistant"`.

    default: assistant

  - `stop_details: BetaStopDetails or null`

    Structured information about why model output stopped.

    This is `null` when the `stop_reason` has no additional detail to report.

    - `BetaRefusalStopDetails object`

      Structured information about a refusal.

      - `type: "refusal"`

        default: refusal

      - `category: "cyber" or "bio" or "frontier_llm" or 3 more or null`

        The policy category that triggered the refusal.

        `null` when the refusal doesn't map to a named category.

        - `"cyber"`

          The request could enable cyber harm, such as malware or exploit development. Benign cybersecurity work can also trigger this category.

        - `"bio"`

          The request could enable biological harm, such as dangerous lab methods. Beneficial life sciences work can also trigger this category.

        - `"frontier_llm"`

          The request may involve work that could speed up frontier AI development. Adjacent AI research work can also trigger this category.

        - `"reasoning_extraction"`

          The request asks the model to reproduce its internal reasoning in the response text. To get reasoning in a structured form instead, use [adaptive thinking](https://platform.claude.com/docs/en/build-with-claude/adaptive-thinking?sdk=http).

        - `"general_harms"`

          The request could be related to an area that was determined as harmful. Benign work might sometimes trigger this category.

        - `"cryptanalysis"`

          The request could help with research aimed at breaking widely used cryptography deployed in real-world systems, including legacy or deprecated schemes, or at solving the math problems that this cryptography relies on. Benign math and cybersecurity work can also trigger this category.

      - `explanation: string or null`

        Human-readable explanation of the refusal.

        This text is not guaranteed to be stable. `null` when no explanation is available for the category.

      - `fallback_credit_token: string or null`

        Opaque code that refunds the cache-miss cost when retrying this refused
        request on the fallback model. Pass it as `fallback_credit_token` on the
        retry request. Expires 5 minutes after the refusal.

        The retry is sent either with the same request body (`system`, `messages`,
        `tools`, and other render-shaping fields), or with the same body plus one
        appended `assistant` message whose content is the partial text (with any
        trailing whitespace stripped from the final text block) and paired
        server-tool blocks from this refusal — which also authorizes that
        appended turn as an assistant-prefill continuation on models that otherwise
        disallow prefill. A token minted mid-server-tool-loop whose partial content
        was continuable may only be redeemed the second way — if a same-body retry
        is rejected with a 400 saying the token must be redeemed by continuing the
        partial response, retry the second way instead. Either way: same workspace,
        same platform; a mismatch is a 400. Resending a token for an already-warm
        prefix is permitted but yields no additional credit.

        `null` when the refused model isn't eligible for a fallback credit.

      - `fallback_has_prefill_claim: boolean or null`

        Whether the accompanying `fallback_credit_token` may be redeemed with the
        appended-assistant retry form. Only set when `fallback_credit_token` is
        present.

        `true`: retry by resending the same request body plus one appended
        `assistant` message whose content is this response's `content` with any
        trailing whitespace stripped from the final text block and unpaired
        `tool_use` blocks omitted (the same appended-turn shape described on
        `fallback_credit_token`), with the token attached. `false`: retry by
        resending the original request body unchanged, with the token attached —
        the appended-assistant form is not available for this refusal (no
        continuable partial content, or the request uses `output_format` or a
        `tool_choice` that forces tool use). One exception: when the request used
        `output_format` or a forced `tool_choice` and the refusal arrived after
        server tools (including MCP connector tools) had already executed, the
        token may not be redeemable by either retry form; if the exact-body retry
        is then rejected with a 400 saying the token must be redeemed by
        continuing the partial response, discard the token and retry without it.

        Advisory: if an appended-assistant retry is rejected with a 400 despite
        `true`, fall back to resending the original request body with the token.

      - `recommended_model: string or null`

        The server's suggested retry target for this refusal. Populated when a fallback attempt could not be made (the fallback model's rate limit was exhausted, or it was overloaded); names the fallback model the caller can retry directly. Null otherwise.

      - `resumption: BetaRefusalStopDetailsResumption or null`

        Whether another model can take over the turn with a token. `null` when the request does not enable `resumption`. When it is set, `fallback_credit_token` and `fallback_has_prefill_claim` are `null`.

        - `BetaResumptionAvailableOnOtherModel object`

          This refusal has a token for another model.

          - `type: "available_on_other_model"`

            default: available_on_other_model

          - `token: string`

            Opaque token that lets another model take over the turn. Send the request again with `model` set to a permitted fallback target of the model that refused, without `fallbacks`, and with `resumption` set to `{"type": "enabled", "token": "..."}`, using this value as the token. To continue the turn, end `messages` in all of the complete blocks of the turn. To start again, send none of them. The token expires 5 minutes after the refusal.

        - `BetaResumptionUnavailable object`

          This stop has no token.

          - `type: "unavailable"`

            default: unavailable

    - `BetaPauseStopDetails object`

      The server paused the turn. The caller continues it by sending the request again with the response's content at the end of `messages` in an `assistant` message. That request also sends the token, or disables `resumption`.

      - `type: "pause_turn"`

        default: pause_turn

      - `resumption: BetaStopDetailsResumption`

        Whether this stop has a token.

        - `BetaResumptionAvailable object`

          This stop has a token.

          - `type: "available"`

            default: available

          - `token: string`

            Opaque token that continues the turn. Send the request again with the response's content at the end of `messages` in an `assistant` message, and `resumption` set to `{"type": "enabled", "token": "..."}`, using this value as the token.

            Store the token and send it back unchanged, within 24 hours. It can be far larger than the rest of the response, and its size and encoding can change.

        - `BetaResumptionUnavailable object`

          This stop has no token.

    - `BetaMaxTokensStopDetails object`

      The response reached `max_tokens`.

      - `type: "max_tokens"`

        default: max_tokens

      - `resumption: BetaStopDetailsResumption`

        Whether this stop has a token.

    - `BetaServerTimeoutStopDetails object`

      The response reached the server timeout.

      - `type: "server_timeout"`

        default: server_timeout

      - `resumption: BetaStopDetailsResumption`

        Whether this stop has a token.

    - `BetaEndTurnStopDetails object`

      The model reached a natural stopping point.

      - `type: "end_turn"`

        default: end_turn

    - `BetaToolUseStopDetails object`

      The model called one or more tools.

      - `type: "tool_use"`

        default: tool_use

    - `BetaStopSequenceStopDetails object`

      The model wrote a stop sequence.

      - `type: "stop_sequence"`

        default: stop_sequence

    - `BetaCompactionStopDetails object`

      The server compacted the conversation.

      - `type: "compaction"`

        default: compaction

    - `BetaModelContextWindowExceededStopDetails object`

      The turn filled the model's context window.

      - `type: "model_context_window_exceeded"`

        default: model_context_window_exceeded

    - `BetaSchemaEnforcementFailedStopDetails object`

      The model's output didn't match your schema.

      - `type: "schema_enforcement_failed"`

        default: schema_enforcement_failed

  - `stop_reason: BetaStopReason or null`

    The reason the response stopped.

    Possible values:

    * `"end_turn"`: The model reached a natural stopping point.
    * `"max_tokens"`: The response reached your `max_tokens` limit or the model's maximum.
    * `"stop_sequence"`: The model generated one of your `stop_sequences`.
    * `"tool_use"`: The model called one or more tools.
    * `"pause_turn"`: The API paused a long-running turn. To continue, send the response back as-is in another request.
    * `"refusal"`: Streaming classifiers intervened to handle a possible policy violation.
    * `"model_context_window_exceeded"`: The model reached its context window limit.
    * `"schema_enforcement_failed"`: The model's output didn't match the schema of your output format or strict tool. Discard the response, and don't run its tool calls.

    This value is null only in the `message_start` event of a streaming response.

    - `"end_turn"`

    - `"max_tokens"`

    - `"stop_sequence"`

    - `"tool_use"`

    - `"pause_turn"`

    - `"server_timeout"`

    - `"compaction"`

    - `"refusal"`

    - `"model_context_window_exceeded"`

    - `"schema_enforcement_failed"`

  - `stop_sequence: string or null`

    Which custom stop sequence was generated, if any.

    This value will be a non-null string if one of your custom stop sequences was generated.

  - `usage: BetaUsage`

    Billing and rate-limit usage.

    Anthropic's API bills and rate-limits by token counts, as tokens represent the underlying cost to our systems.

    Under the hood, the API transforms requests into a format suitable for the model. The model's output then goes through a parsing stage before becoming an API response. As a result, the token counts in `usage` will not match one-to-one with the exact visible content of an API request or response.

    For example, `output_tokens` will be non-zero, even for an empty string response from Claude.

    Total input tokens in a request is the summation of `input_tokens`, `cache_creation_input_tokens`, and `cache_read_input_tokens`.

    - `cache_creation: BetaCacheCreation or null`

      Breakdown of cached tokens by TTL

      - `ephemeral_1h_input_tokens: number`

        The number of input tokens used to create the 1 hour cache entry.

        default: 0, minimum: 0

      - `ephemeral_5m_input_tokens: number`

        The number of input tokens used to create the 5 minute cache entry.

        default: 0, minimum: 0

    - `cache_creation_input_tokens: number or null`

      The number of input tokens used to create the cache entry.

      minimum: 0

    - `cache_read_input_tokens: number or null`

      The number of input tokens read from the cache.

      minimum: 0

    - `fallback_credit: BetaFallbackCreditUsage or null`

      Outcome of the `fallback_credit_token` presented on this request.

      Present on every response to a non-batch request that carried a
      `fallback_credit_token`, in either redemption mode; absent otherwise (batch
      items accept and ignore the token and carry no outcome object).

      - `status: BetaFallbackCreditRedeemed or BetaFallbackCreditNotApplied`

        Whether the fallback-credit reprice was applied to this response's billing.

        A union discriminated on `type`. `redeemed`: the retry is billed as if
        the conversation had been on the retry model all along — including when the
        resulting shift is zero because there was nothing to move. `not_applied`:
        no reprice was applied; the arm's `reason` says why.

        - `BetaFallbackCreditRedeemed object`

          The reprice was applied: the retry is billed as if the conversation
          had been on the retry model all along.

          - `type: "redeemed"`

            default: redeemed

        - `BetaFallbackCreditNotApplied object`

          No reprice was applied; `reason` says why.

          - `type: "not_applied"`

            default: not_applied

          - `reason: "body_mismatch" or "continuation_excluded" or "continuation_only" or 9 more`

            Why the reprice was not applied.

            A closed enum; additions to the redemption-check vocabulary arrive as
            deliberate schema updates.

            - `"body_mismatch"`

            - `"continuation_excluded"`

            - `"continuation_only"`

            - `"expired"`

            - `"invalid_target_model"`

            - `"not_enabled"`

            - `"reprice_unavailable"`

            - `"temporarily_unavailable"`

            - `"variant_fields_present"`

            - `"wrong_organization"`

            - `"wrong_platform"`

            - `"wrong_workspace"`

          - `remove_to_redeem: optional array of string or null`

            Request fields to remove before retrying, so the retry can redeem this
            token.

            Present exactly when `reason` is `variant_fields_present` — never null,
            never an empty array; absent otherwise. Fields are named only from your own request, and only after
            the sealed variant hash matched. A served best-effort retry has already
            been billed at normal price; nothing redeems retroactively, but a corrected
            re-send inside the token's five-minute window can still redeem.

    - `inference_geo: string or null`

      The geographic region where inference was performed for this request.

    - `input_tokens: number`

      The number of input tokens which were used.

      minimum: 0

    - `iterations: BetaIterationsUsage or null`

      Per-iteration token usage breakdown.

      Each entry represents one sampling iteration, with its own input/output token counts and cache statistics, discriminated by `type`. For `message` entries (model sampling iterations, such as the turns of a server-side tool use loop), this allows you to:

      - Calculate the context window size from the last `message` entry
      - Understand token accumulation across server-side tool use loops

      A `compaction` entry reports the token usage of the compaction operation itself — the server-side request that summarizes the context being closed — NOT the size of the context that was compacted away, and its token counts can be much smaller than that closed context (for example, a compaction that closes a ~200k-token context can report only a few thousand tokens). Do not derive the context window size from a `compaction` entry, even when it is the last entry. A `compaction` entry's tokens are not included in the top-level `usage` fields. When an input-token trigger is in effect (the default — 150,000 tokens unless configured otherwise), each `compaction` entry closes a context that had reached at least that threshold, though the context can exceed it by the final iteration's output and tool results.

      - `BetaMessageIterationUsage object`

        Token usage for a sampling iteration.

        - `type: "message"`

          Usage for a sampling iteration

          default: message

        - `cache_creation: BetaCacheCreation or null`

          Breakdown of cached tokens by TTL

        - `cache_creation_input_tokens: number`

          The number of input tokens used to create the cache entry.

          default: 0, minimum: 0

        - `cache_read_input_tokens: number`

          The number of input tokens read from the cache.

          default: 0, minimum: 0

        - `input_tokens: number`

          The number of input tokens which were used.

          minimum: 0

        - `model: Model or null`

          The model that will complete your prompt.

          See [models](https://docs.anthropic.com/en/docs/models-overview) for additional details and options.

        - `output_tokens: number`

          The number of output tokens which were used.

          minimum: 0

      - `BetaCompactionIterationUsage object`

        Token usage for a compaction iteration.

        - `type: "compaction"`

          Usage for a compaction iteration

          default: compaction

        - `cache_creation: BetaCacheCreation or null`

          Breakdown of cached tokens by TTL

        - `cache_creation_input_tokens: number`

          The number of input tokens used to create the cache entry.

          default: 0, minimum: 0

        - `cache_read_input_tokens: number`

          The number of input tokens read from the cache.

          default: 0, minimum: 0

        - `input_tokens: number`

          The number of input tokens which were used.

          minimum: 0

        - `output_tokens: number`

          The number of output tokens which were used.

          minimum: 0

      - `BetaAdvisorMessageIterationUsage object`

        Token usage for an advisor sub-inference iteration.

        - `type: "advisor_message"`

          Usage for an advisor sub-inference iteration

          default: advisor_message

        - `cache_creation: BetaCacheCreation or null`

          Breakdown of cached tokens by TTL

        - `cache_creation_input_tokens: number`

          The number of input tokens used to create the cache entry.

          default: 0, minimum: 0

        - `cache_read_input_tokens: number`

          The number of input tokens read from the cache.

          default: 0, minimum: 0

        - `input_tokens: number`

          The number of input tokens which were used.

          minimum: 0

        - `model: Model`

          The model that will complete your prompt.

          See [models](https://docs.anthropic.com/en/docs/models-overview) for additional details and options.

        - `output_tokens: number`

          The number of output tokens which were used.

          minimum: 0

      - `BetaFallbackMessageIterationUsage object`

        Token usage for the fallback-model attempt of a server-side fallback request.

        The terminal entry of a fallback-served turn: when a fallback hop's
        output is the returned message, the entry for the iteration that
        completed it carries this type in place of `message`. A declined hop
        and the serving hop's earlier tool-loop iterations produce `message`
        entries. Whether a fallback model served the response is signalled by
        the presence of this entry in `usage.iterations`.

        - `type: "fallback_message"`

          Usage for the fallback-model attempt that served the response

          default: fallback_message

        - `cache_creation: BetaCacheCreation or null`

          Breakdown of cached tokens by TTL

        - `cache_creation_input_tokens: number`

          The number of input tokens used to create the cache entry.

          default: 0, minimum: 0

        - `cache_read_input_tokens: number`

          The number of input tokens read from the cache.

          default: 0, minimum: 0

        - `input_tokens: number`

          The number of input tokens which were used.

          minimum: 0

        - `model: Model`

          The model that will complete your prompt.

          See [models](https://docs.anthropic.com/en/docs/models-overview) for additional details and options.

        - `output_tokens: number`

          The number of output tokens which were used.

          minimum: 0

    - `output_tokens: number`

      The number of output tokens which were used.

      minimum: 0

    - `output_tokens_details: BetaOutputTokensDetails or null`

      Breakdown of output tokens by category.

      `output_tokens` remains the inclusive, authoritative total used for billing.
      This object provides a read-only decomposition for observability — for example,
      how many of the billed output tokens were spent on internal reasoning that may
      have been summarized before being returned to you.

      - `thinking_tokens: number`

        Number of output tokens the model generated as internal reasoning, including
        the thinking-block delimiter tokens.

        Reflects the raw reasoning the model produced, not the (possibly shorter)
        summarized thinking text returned in the response body. It may differ from the model's exact
        generation count by a small number of tokens. Always ≤ `output_tokens`;
        `output_tokens - thinking_tokens` approximates the non-reasoning output.

        default: 0, minimum: 0

    - `server_tool_use: BetaServerToolUsage or null`

      The number of server tool requests.

      - `web_fetch_requests: number`

        The number of web fetch tool requests.

        default: 0, minimum: 0

      - `web_search_requests: number`

        The number of web search tool requests.

        default: 0, minimum: 0

    - `service_tier: "standard" or "priority" or "batch" or null`

      If the request used the priority, standard, or batch tier.

      - `"standard"`

      - `"priority"`

      - `"batch"`

    - `speed: "standard" or "fast" or null`

      The inference speed mode used for this request.

      - `"standard"`

      - `"fast"`

  - `incomplete_content: optional array of BetaIncompleteContentBlock`

    The block that was left out of `content` because the response stopped before the block finished. `[]` when no block was left out or the block is not shown, and in `message_start`: a streaming client builds the list from the block that closes with `incomplete: true`. Do not send an item back in a request.

    - `BetaIncompleteTextBlock object`

      - `type: "incomplete_text"`

        default: incomplete_text

      - `citations: array of BetaTextCitation or null`

        - `BetaCitationCharLocation object`

        - `BetaCitationPageLocation object`

        - `BetaCitationContentBlockLocation object`

        - `BetaCitationsWebSearchResultLocation object`

        - `BetaCitationSearchResultLocation object`

      - `text: string`

    - `BetaIncompleteThinkingBlock object`

      - `type: "incomplete_thinking"`

        default: incomplete_thinking

      - `thinking: string`

    - `BetaIncompleteToolUseBlock object`

      - `type: "incomplete_tool_use"`

        default: incomplete_tool_use

      - `name: string`

      - `partial_json: string`

        The input so far. It can be empty, and it can be invalid JSON.

      - `tool_use_id: string`

      - `toolset_name: string or null`

      - `caller: optional BetaToolUseCaller`

        Which party invoked the tool call: the model directly, or a server tool on its behalf.

        - `BetaDirectCaller object`

          Tool invocation directly from the model.

        - `BetaServerToolCaller object`

          Tool invocation generated by a server-side tool.

        - `BetaServerToolCaller20260120 object`

    - `BetaIncompleteServerToolUseBlock object`

      - `type: "incomplete_server_tool_use"`

        default: incomplete_server_tool_use

      - `name: string`

      - `partial_json: string`

        The input so far. It can be empty, and it can be invalid JSON.

      - `tool_use_id: string`

      - `caller: optional BetaToolUseCaller`

        Which party invoked the tool call: the model directly, or a server tool on its behalf.

    - `BetaIncompleteMCPToolUseBlock object`

      - `type: "incomplete_mcp_tool_use"`

        default: incomplete_mcp_tool_use

      - `name: string`

      - `partial_json: string`

        The input so far. It can be empty, and it can be invalid JSON.

      - `server_name: string`

      - `tool_use_id: string`

  - `input_transformations: optional array of BetaInputTransformation or null`

    Changes the API made to the request's input before showing it to the model,
    and blocks that failed a binding check but were left unchanged: one entry per
    block, in request order. Two entry types today. `thinking_dropped` — a
    `thinking`, `redacted_thinking` or `connector_text` block from the request's
    `messages` that was removed from the prompt instead of being shown to the
    model because it failed a binding check. `thinking_mismatch_allowed` — a
    `thinking` or `redacted_thinking` block that failed the conversation check
    (the conversation before it differs from the one it was created in, or it
    carries no record of one on a model that requires it) and was shown to the
    model all the same, because that check is not enforced for this request.
    More entry types may be added over time; ignore types you do not recognize.

    Requires `anthropic-beta: thinking-binding-controls-2026-08-01`. With this
    header, models that support extended thinking always return this array, even
    if it's empty (`[]`). Without the header, the API can still remove blocks but
    won't report them. Removed blocks don't count toward `usage.input_tokens`;
    blocks left in place do. When streaming, the array arrives in `message_start`.
    If a `message_delta` event sends the array again, use the last copy. After a
    mid-stream server-side model fallback, that copy lists the entries for the
    model that served the response.

    - `BetaThinkingDroppedInputTransformation object`

      - `type: "thinking_dropped"`

        Always `thinking_dropped` for this entry type.

        default: thinking_dropped

      - `path: string`

        Where the removed block was in your request, as `messages.{i}.content.{j}`:
        `i` indexes the `messages` array you sent and `j` that message's `content`
        array — the same form error messages use.

      - `reason: "model_binding_mismatch" or "prefix_binding_mismatch" or "organization_binding_mismatch" or "end_user_binding_mismatch"`

        Which binding check removed the block: `model_binding_mismatch` — it was
        created by a model whose reasoning the requested model may not read;
        `prefix_binding_mismatch` — the conversation before it differs from the
        conversation it was created in (the rest of that turn's consecutive thinking
        blocks are removed with it, each with this reason);
        `organization_binding_mismatch` — it was created under a different
        organization (an Anthropic organization, AWS account or Google Cloud project)
        and this organization is not one of its additional organizations;
        `end_user_binding_mismatch` — it was created for a different end user, or
        was removed by the consumer-organization binding. A block that would fail
        several checks reports one reason, in this order of precedence:
        `organization_binding_mismatch`, `end_user_binding_mismatch`,
        `model_binding_mismatch`, `prefix_binding_mismatch`.

        - `"model_binding_mismatch"`

        - `"prefix_binding_mismatch"`

        - `"organization_binding_mismatch"`

        - `"end_user_binding_mismatch"`

    - `BetaThinkingMismatchAllowedInputTransformation object`

      - `type: "thinking_mismatch_allowed"`

        Always `thinking_mismatch_allowed` for this entry type.

        default: thinking_mismatch_allowed

      - `path: string`

        Where the block is in your request, as `messages.{i}.content.{j}`:
        `i` indexes the `messages` array you sent and `j` that message's `content`
        array — the same form error messages use.

      - `reason: "model_binding_mismatch" or "prefix_binding_mismatch" or "organization_binding_mismatch" or "end_user_binding_mismatch"`

        Which binding check the block failed; the block was shown to the model all
        the same. Always `prefix_binding_mismatch` today — the conversation before
        the block differs from the conversation it was created in, or the block
        carries no record of one on a model that requires it. Were the check
        enforced for this request, the block would have been removed or the request
        rejected (`thinking.block_binding.prefix_mismatch_behavior`). A removal also
        takes the rest of that turn's consecutive thinking blocks, whereas here each
        block is checked on its own, so `thinking_mismatch_allowed` entries are a
        lower bound on what enforcement would remove.

        - `"model_binding_mismatch"`

        - `"prefix_binding_mismatch"`

        - `"organization_binding_mismatch"`

        - `"end_user_binding_mismatch"`

- `BetaRawMessageStreamEvent = BetaRawMessageStartEvent or BetaRawMessageDeltaEvent or BetaRawMessageStopEvent or 3 more`

  - `BetaRawMessageStartEvent object`

    - `type: "message_start"`

      default: message_start

    - `message: BetaMessage`

  - `BetaRawMessageDeltaEvent object`

    - `type: "message_delta"`

      default: message_delta

    - `context_management: BetaContextManagementResponse or null`

      Information about context management strategies applied during the request

    - `delta: object`

      - `container: BetaContainer or null`

        Information about the container used in this request.

        This will be non-null if a container tool (e.g. code execution) was used.

      - `stop_details: BetaStopDetails or null`

        Structured information about why model output stopped.

        This is `null` when the `stop_reason` has no additional detail to report.

      - `stop_reason: BetaStopReason or null`

      - `stop_sequence: string or null`

    - `usage: BetaMessageDeltaUsage`

      Billing and rate-limit usage.

      Anthropic's API bills and rate-limits by token counts, as tokens represent the underlying cost to our systems.

      Under the hood, the API transforms requests into a format suitable for the model. The model's output then goes through a parsing stage before becoming an API response. As a result, the token counts in `usage` will not match one-to-one with the exact visible content of an API request or response.

      For example, `output_tokens` will be non-zero, even for an empty string response from Claude.

      Total input tokens in a request is the summation of `input_tokens`, `cache_creation_input_tokens`, and `cache_read_input_tokens`.

      - `cache_creation_input_tokens: number or null`

        The cumulative number of input tokens used to create the cache entry.

        minimum: 0

      - `cache_read_input_tokens: number or null`

        The cumulative number of input tokens read from the cache.

        minimum: 0

      - `fallback_credit: BetaFallbackCreditUsage or null`

        Outcome of the `fallback_credit_token` presented on this request.

        Present on every response to a non-batch request that carried a
        `fallback_credit_token`, in either redemption mode; absent otherwise (batch
        items accept and ignore the token and carry no outcome object).

      - `input_tokens: number or null`

        The cumulative number of input tokens which were used.

        minimum: 0

      - `iterations: BetaIterationsUsage or null`

        Per-iteration token usage breakdown.

        Each entry represents one sampling iteration, with its own input/output token counts and cache statistics, discriminated by `type`. For `message` entries (model sampling iterations, such as the turns of a server-side tool use loop), this allows you to:

        - Calculate the context window size from the last `message` entry
        - Understand token accumulation across server-side tool use loops

        A `compaction` entry reports the token usage of the compaction operation itself — the server-side request that summarizes the context being closed — NOT the size of the context that was compacted away, and its token counts can be much smaller than that closed context (for example, a compaction that closes a ~200k-token context can report only a few thousand tokens). Do not derive the context window size from a `compaction` entry, even when it is the last entry. A `compaction` entry's tokens are not included in the top-level `usage` fields. When an input-token trigger is in effect (the default — 150,000 tokens unless configured otherwise), each `compaction` entry closes a context that had reached at least that threshold, though the context can exceed it by the final iteration's output and tool results.

      - `output_tokens: number`

        The cumulative number of output tokens which were used.

      - `output_tokens_details: BetaOutputTokensDetails or null`

        Breakdown of output tokens by category.

        `output_tokens` remains the inclusive, authoritative total used for billing.
        This object provides a read-only decomposition for observability — for example,
        how many of the billed output tokens were spent on internal reasoning that may
        have been summarized before being returned to you.

      - `server_tool_use: BetaServerToolUsage or null`

        The number of server tool requests.

    - `input_transformations: optional array of BetaInputTransformation or null`

      Changes the API made to the request's input before showing it to the model,
      and blocks that failed a binding check but were left unchanged: one entry per
      block, in request order. Two entry types today. `thinking_dropped` — a
      `thinking`, `redacted_thinking` or `connector_text` block from the request's
      `messages` that was removed from the prompt instead of being shown to the
      model because it failed a binding check. `thinking_mismatch_allowed` — a
      `thinking` or `redacted_thinking` block that failed the conversation check
      (the conversation before it differs from the one it was created in, or it
      carries no record of one on a model that requires it) and was shown to the
      model all the same, because that check is not enforced for this request.
      More entry types may be added over time; ignore types you do not recognize.

      Requires `anthropic-beta: thinking-binding-controls-2026-08-01`. With this
      header, models that support extended thinking always return this array, even
      if it's empty (`[]`). Without the header, the API can still remove blocks but
      won't report them. Removed blocks don't count toward `usage.input_tokens`;
      blocks left in place do. When streaming, the array arrives in `message_start`.
      If a `message_delta` event sends the array again, use the last copy. After a
      mid-stream server-side model fallback, that copy lists the entries for the
      model that served the response.

      - `BetaThinkingDroppedInputTransformation object`

      - `BetaThinkingMismatchAllowedInputTransformation object`

  - `BetaRawMessageStopEvent object`

    - `type: "message_stop"`

      default: message_stop

  - `BetaRawContentBlockStartEvent object`

    - `type: "content_block_start"`

      default: content_block_start

    - `content_block: BetaTextBlock or BetaThinkingBlock or BetaRedactedThinkingBlock or 15 more`

      - `BetaTextBlock object`

      - `BetaThinkingBlock object`

      - `BetaRedactedThinkingBlock object`

      - `BetaToolUseBlock object`

      - `BetaServerToolUseBlock object`

      - `BetaWebSearchToolResultBlock object`

      - `BetaWebFetchToolResultBlock object`

      - `BetaAdvisorToolResultBlock object`

      - `BetaCodeExecutionToolResultBlock object`

      - `BetaBashCodeExecutionToolResultBlock object`

      - `BetaTextEditorCodeExecutionToolResultBlock object`

      - `BetaToolSearchToolResultBlock object`

      - `BetaMCPToolUseBlock object`

      - `BetaMCPToolResultBlock object`

      - `BetaContainerUploadBlock object`

        Response model for a file uploaded to the container.

      - `BetaCompactionBlock object`

        A summary that stands in for the messages it summarizes.

        A block that carries a `signature` (the compact-2026-09-04 beta) never has
        null content. A block without a `signature` has null content when no
        summary was produced. A block with null content can be sent back as
        returned, and the server ignores it.

      - `BetaFallbackBlock object`

        Marks the point in `content` where one model's output gives way to the next.

        One block appears per hop where a preceding model actually ran this turn and
        declined. A turn where no preceding model ran and declined has no such
        boundary and carries no block — the signal for whether a fallback model
        served the response is the presence of a `fallback_message` entry in
        `usage.iterations`, not this block.

        The block is treated like a server-tool content block for streaming: it
        arrives via the standard `content_block_start` / `content_block_stop`
        pair and carries no deltas.

      - `BetaMCPToolListingBlock object`

        The tool listing the server fetched from an MCP server while producing
        this response. Send the assistant message back unchanged, this block
        included, so later requests use this listing instead of asking the MCP
        server again.

    - `index: number`

  - `BetaRawContentBlockDeltaEvent object`

    - `type: "content_block_delta"`

      default: content_block_delta

    - `delta: BetaRawContentBlockDelta`

      - `BetaTextDelta object`

        - `type: "text_delta"`

          default: text_delta

        - `text: string`

      - `BetaInputJSONDelta object`

        - `type: "input_json_delta"`

          default: input_json_delta

        - `partial_json: string`

      - `BetaCitationsDelta object`

        - `type: "citations_delta"`

          default: citations_delta

        - `citation: BetaCitationCharLocation or BetaCitationPageLocation or BetaCitationContentBlockLocation or 2 more`

          - `BetaCitationCharLocation object`

          - `BetaCitationPageLocation object`

          - `BetaCitationContentBlockLocation object`

          - `BetaCitationsWebSearchResultLocation object`

          - `BetaCitationSearchResultLocation object`

      - `BetaThinkingDelta object`

        - `type: "thinking_delta"`

          default: thinking_delta

        - `estimated_tokens: number or null`

          Estimated number of thinking tokens generated since the previous count in this response. Sum the values across the response's `thinking_delta` events for a progress indicator. Present whenever the `thinking-token-count-2026-05-13` beta is set; `null` unless thinking text is being withheld (for example, when `thinking.display` is `"omitted"`) and a count is due. Each count is a non-negative multiple of a fixed quantum and the cadence is rate-limited, so this is a deliberately lossy display hint, not a billable count; `usage.output_tokens` remains authoritative.

        - `thinking: string`

          The incremental `thinking` text for this content block. Concatenate the `thinking` values of successive `thinking_delta` events to assemble the block's full `thinking` value.

      - `BetaSignatureDelta object`

        - `type: "signature_delta"`

          default: signature_delta

        - `signature: string`

          The `signature` for this thinking block: an opaque value used to verify that the block was generated by Claude when it is passed back to the API. Delivered in a `signature_delta` event just before the block's `content_block_stop` event.

      - `BetaCompactionContentBlockDelta object`

        - `type: "compaction_delta"`

          default: compaction_delta

        - `content: string or null`

        - `encrypted_content: string or null`

          Opaque metadata from prior compaction, to be round-tripped verbatim

    - `index: number`

    - `replayed: optional boolean`

      `true` when the response that returned the token already showed this output.

  - `BetaRawContentBlockStopEvent object`

    - `type: "content_block_stop"`

      default: content_block_stop

    - `index: number`

    - `incomplete: optional boolean`

      `true` when the block is left out of `content`, because the response stopped or a fallback model took over before the block was complete. A `fallback` block that follows has the same `index`. Do not run an incomplete `tool_use` block, or parse the input of an incomplete `tool_use`, `server_tool_use` or `mcp_tool_use` block. `false` when the block is in `content`.

## Errors

Any method can also return the general [HTTP errors](https://platform.claude.com/docs/en/api/errors?sdk=http).

Each code below is the value of `error.details.error_code` in the response body.

On a streaming call, the errors listed below apply when the API rejects the request before the stream starts. Once the stream has started, the response status is already 200, so a later error comes through the stream, with no status of its own. To identify it, use `error.details.error_code` if the error has one, and `error.type` if not.

- `access_transparency_not_approved` (HTTP status 400)

  Access Transparency applies to this request, and Anthropic has not approved Access Transparency for the request's user profile or, if there is none, for the organization. Use an approved user profile, use a workspace without Access Transparency if your organization has one, or contact Anthropic support.

- `available_tools_limit_exceeded` (HTTP status 400)

  The tools available after a message exceed a limit on their number or their size.

- `claude_code_key_creator_not_member` (HTTP status 400)

  The API key belongs to the Claude Code workspace, and the user who created it is no longer a member of the organization or of that workspace.

- `claude_code_version_too_old` (HTTP status 400)

  The request comes from a Claude Code version older than the minimum that the requested model or the organization requires. Update Claude Code, then retry.

- `cmek_key_disabled` (HTTP status 400)

  The workspace's customer-managed encryption key is disabled or revoked. Re-enable the key, then retry.

- `cmek_key_network_blocked` (HTTP status 400)

  The key management service's network access controls blocked the request to the workspace's customer-managed encryption key. The key itself may be healthy.

- `cmek_not_approved` (HTTP status 400)

  Anthropic has not approved customer-managed encryption keys for the organization, project or user profile this request applies to, or has paused or withdrawn its approval. If you did not expect this, contact Anthropic.

- `compaction_block_ambiguous` (HTTP status 400)

  `messages` holds more than one `compaction` block with content. Send only the block the conversation returned last.

- `compaction_block_misplaced` (HTTP status 400)

  The `compaction` block is not the first block of the conversation, or is in a `system` message.

- `compaction_content_mismatch` (HTTP status 400)

  The `compaction` block's `content` differs from the text its `signature` recorded.

- `compaction_incomplete_turn` (HTTP status 400)

  The compaction request ends on an `assistant` turn that is not finished.

- `compaction_nothing_to_summarize` (HTTP status 400)

  `messages` holds no `user` or `assistant` content to summarize or adopt.

- `compaction_signature_invalid` (HTTP status 400)

  The `compaction` block's `signature` does not verify.

- `compaction_too_many_tool_references` (HTTP status 400)

  The conversation references more distinct tools than a `compaction` block can record.

- `compaction_tool_changes_mismatch` (HTTP status 400)

  The `compaction` block's `tool_changes` differs from what was returned with the block.

- `document_text_limit_exceeded` (HTTP status 400)

  The request's PDFs hold too much text, or its cited documents and web search results could be split into too many sentences. Send less text.

- `domain_not_allowed` (HTTP status 400)

  The `allowed_domains` list for a web search or web fetch tool includes a domain that these tools aren't allowed to use for this request. Remove the entries listed in this error's `domains` field from `allowed_domains`, then retry.

- `human_review_exemption_not_approved` (HTTP status 400)

  Human review is off for this request, and Anthropic has not approved that for the user profile the request names or, if none is named or attached to the workspace, for the organization. Name an approved user profile, use a workspace with human review on, or contact Anthropic support.

- `image_dimensions_too_large` (HTTP status 400)

  The longest side of one or more images in the request exceeds the image size limit. Scale each image in `paths` so that neither side exceeds `max_side_length_pixels`, or remove it, then retry.

- `inference_geo_required` (HTTP status 400)

  The request sets no `inference_geo`, and its workspace has no default inference geo that the request can use. Set `inference_geo` on the request, or set the workspace's default.

- `mcp_server_name_invalid` (HTTP status 400)

  The model does not accept the name of an MCP server that the request names, in `mcp_servers` or in an `mcp_tool_use` block. Rename the server everywhere the request names it, then retry.

- `media_download_failed` (HTTP status 400)

  One or more images or documents in the request could not be downloaded from their URLs, and trying again is not expected to help. Fix the URL of each block in `paths`, send its content another way, or remove it, then retry.

- `media_processing_failed` (HTTP status 400)

  The content of one or more images or documents in the request is corrupt, is not the kind of file that the block takes, or cannot be rendered. Replace or remove each block in `paths`, then retry. Token counting stops at the first PDF that fails, and then lists only that block.

- `organization_on_hold` (HTTP status 400)

  Anthropic has disabled the organization for trust and safety reasons. An organization disabled for any other reason, such as billing, does not get this code. `appeal_url`, when present, is where the organization can appeal.

- `organization_url_fetch_disabled` (HTTP status 400)

  Anthropic has turned off URL image and document sources, the `web_fetch` tool and `mcp_servers` for the organization, so the request cannot use them.

- `request_body_encoding_invalid` (HTTP status 400)

  The request body is not valid for its `Content-Encoding`.

- `request_body_encoding_unsupported` (HTTP status 400)

  The request's `Content-Encoding` is not supported.

- `request_json_values_limit_exceeded` (HTTP status 400)

  The request body holds more JSON values than the limit. Each string, number, boolean, null, array and object counts, at any depth; object keys do not. Send a request with fewer values.

- `resumption_request_changed` (HTTP status 400)

  The request differs from the paused request in a field that it must keep, or the blocks you appended are not the complete blocks returned before the pause. The message names the first field that differs. Send the same value, or the complete blocks.

- `resumption_token_invalid` (HTTP status 400)

  `resumption.token` is malformed or was not issued by Anthropic. Send the token from the paused response, unchanged.

- `resumption_token_required` (HTTP status 400)

  With `resumption` enabled, only a token can continue this response. Send the token from the paused response. If it has no token, start a new turn or disable `resumption`.

- `resumption_token_unusable` (HTTP status 400)

  The request could not continue from `resumption.token`. To start a new turn, remove the token and the blocks you appended, or on a Thread, create a new Thread.

- `storage_not_approved` (HTTP status 400)

  Anthropic has not approved keeping data in a customer-owned storage bucket for the organization, project or user profile this request applies to, or has paused or withdrawn its approval. If you did not expect this, contact Anthropic.

- `thread_already_continued` (HTTP status 400)

  The response that `previous_message_id` names has already been continued, and each response can be continued only once. Continue from the Thread's most recent response `id`.

- `thread_continue_in_flight` (HTTP status 400)

  Another request is still continuing from the same `previous_message_id`. Wait for it to complete and continue from its response `id`, or replay the full conversation with `thread: {"type": "create"}`.

- `thread_fingerprint_mismatch` (HTTP status 400)

  A field that must stay the same across a Thread's turns differs from the value stored with the Thread; the message names each such field. Send the stored values, or replay the full conversation with `thread: {"type": "create"}` to change them.

- `thread_unsupported_request` (HTTP status 400)

  The request combines `thread` with a request field or an organization setting that Threads do not support; `unsupported`, when present, names it. Send the full conversation without `thread`, or change that field.

- `tool_name_conflict` (HTTP status 400)

  A tool made available in `messages` takes a name that an available tool of another kind, or of another MCP server, already holds.

- `tool_reference_unresolved` (HTTP status 400)

  A tool change or MCP tool listing references a tool or MCP server that is not defined at that position in the conversation.

- `user_profile_required` (HTTP status 400)

  The request sets `billing_policy.bill_to` to `"user_profile"` but names no user profile. Name the profile to bill in the `anthropic-user-profile-id` header.

- `linked_organization_billing_unavailable` (HTTP status 402)

  Anthropic cannot currently bill the organization linked to the request's user profile, for a reason that lies with that organization's own account. The response does not say what the reason is.

- `linked_organization_spend_limit_reached` (HTTP status 402)

  The organization linked to the request's user profile has reached a spend limit that it set, or lacks credit for the request. The response does not say which applies.

- `linked_billing_required` (HTTP status 403)

  The organization can only send requests that are billed to a customer through Linked billing. This request doesn't bill a user profile, or it bills one that's linked to the organization itself. Set `billing_policy.bill_to` to `"user_profile"` and name the customer's user profile in the `anthropic-user-profile-id` header.

- `organization_mcp_servers_disabled` (HTTP status 403)

  An admin of the organization has turned off MCP servers in the Console, so the request cannot use `mcp_servers`.

- `organization_media_urls_disabled` (HTTP status 403)

  An admin of the organization has turned off URL sources in the Console, so the request cannot give an image or document by URL.

- `permission_not_held` (HTTP status 403)

  The user or service account that the request acts for doesn't have a permission that the request needs. An organization admin can give them a role that includes it.

- `user_profile_billing_not_authorized` (HTTP status 403)

  The customer that the request's user profile represents has not authorized the caller to bill them, or the authorization that the request's credential uses has ended. The response does not say which applies.

- `user_profile_not_billable` (HTTP status 403)

  The request's user profile cannot be billed. The response gives no more specific error code and does not say what the reason is.

- `thread_not_found` (HTTP status 404)

  No usable Thread state was found for `previous_message_id`. Replay the full conversation with `thread: {"type": "create"}` to start a new Thread.

- `skill_read_blocked_undecryptable` (HTTP status 409)

  A custom skill the request names is stored under an encryption key state the workspace cannot currently decrypt.

- `request_body_too_large_after_decoding` (HTTP status 413)

  The compressed request body exceeds the request size limit once decoded.

- `contract_spend_limit_reached` (HTTP status 429)

  The organization has reached the spend limit of its contract.

- `enforced_spend_limit_reached` (HTTP status 429)

  The organization has crossed the monthly API usage threshold of its API tier.

- `ramp_limit_exceeded` (HTTP status 429)

  The request would exceed a ramp limit, which caps how fast usage can grow. Retry after the time in the `retry-after` header.

- `schema_compilation_rate_limit_exceeded` (HTTP status 429)

  The request's JSON schemas can't be compiled now, usually because the organization reached its schema compilation limit. Retry after the time in the `retry-after` header.

- `authorization_check_inconclusive` (HTTP status 503)

  A required authorization check could not be completed for this request, and retrying will not help. Contact Anthropic support.

- `authorization_check_unavailable` (HTTP status 503)

  One of the organization's approvals from Anthropic could not be read right now, so nothing was done. Retry, after the `Retry-After` delay if the response gives one.

- `cmek_key_unreachable` (HTTP status 503)

  The workspace's customer-managed encryption key could not be reached. Retry the request; if this continues, check that the key is available in your key management service, or contact Anthropic support.

- `storage_not_ready` (HTTP status 503)

  This workspace's storage isn't ready. Try again in a minute. If it still isn't ready after 10 minutes, check its status under Storage destinations in the Claude Console, then contact your Anthropic account team.

- `compaction_unavailable` (HTTP status 529)

  The compaction could not be completed for a transient server reason. Retry the request.

- `resumption_token_check_unavailable` (HTTP status 529)

  The server cannot check `resumption.token`, for a temporary reason. The token stays usable. Send the same request again.

## Example

```bash
curl https://api.anthropic.com/v1/messages \
    -H 'Content-Type: application/json' \
    -H 'anthropic-version: 2026-10-21' \
    -H "Authorization: Bearer $ANTHROPIC_API_KEY" \
    --max-time 600 \
    -d '{
          "max_tokens": 1024,
          "messages": [
            {
              "content": "Hello, world",
              "role": "user"
            }
          ],
          "model": "claude-opus-5-5",
          "stream": false,
          "system": [
            {
              "text": "Today'\''s date is 2024-06-01.",
              "type": "text"
            }
          ],
          "thinking": {
            "type": "adaptive"
          },
          "tools": [
            {
              "input_schema": {
                "type": "object",
                "properties": {
                  "location": {
                    "description": "The city and state, e.g. San Francisco, CA",
                    "type": "string"
                  },
                  "unit": {
                    "description": "Unit for the output - one of (celsius, fahrenheit)",
                    "type": "string"
                  }
                },
                "required": [
                  "location"
                ]
              },
              "name": "name"
            }
          ]
        }'
```

### Response (200)

```json
{
  "id": "msg_013Zva2CMHLNnXjNJJKqJ2EF",
  "container": {
    "id": "container_011CpZohnwH4vuy7gazohgSP",
    "expires_at": "2019-12-27T18:11:19.117Z",
    "skills": [
      {
        "skill_id": "pdf",
        "type": "anthropic",
        "version": "latest"
      }
    ]
  },
  "content": [
    {
      "citations": null,
      "text": "Hi! My name is Claude.",
      "type": "text"
    }
  ],
  "context_management": {
    "applied_edits": [
      {
        "cleared_input_tokens": 0,
        "cleared_tool_uses": 0,
        "type": "clear_tool_uses_20250919"
      }
    ]
  },
  "diagnostics": null,
  "model": "claude-opus-5-5",
  "role": "assistant",
  "stop_details": null,
  "stop_reason": "end_turn",
  "stop_sequence": null,
  "type": "message",
  "usage": {
    "cache_creation": {
      "ephemeral_1h_input_tokens": 0,
      "ephemeral_5m_input_tokens": 0
    },
    "cache_creation_input_tokens": 2051,
    "cache_read_input_tokens": 2051,
    "fallback_credit": {
      "status": {
        "type": "redeemed"
      }
    },
    "inference_geo": "global",
    "input_tokens": 2095,
    "iterations": [
      {
        "cache_creation": {
          "ephemeral_1h_input_tokens": 0,
          "ephemeral_5m_input_tokens": 0
        },
        "cache_creation_input_tokens": 0,
        "cache_read_input_tokens": 0,
        "input_tokens": 0,
        "model": "claude-opus-5-6",
        "output_tokens": 0,
        "type": "message"
      }
    ],
    "output_tokens": 503,
    "output_tokens_details": {
      "thinking_tokens": 0
    },
    "server_tool_use": {
      "web_fetch_requests": 2,
      "web_search_requests": 0
    },
    "service_tier": "standard",
    "speed": "standard"
  },
  "incomplete_content": [
    {
      "citations": [
        {
          "cited_text": "The grass is green. The sky is blue.",
          "document_index": 0,
          "document_title": "My Document",
          "end_char_index": 36,
          "file_id": "file_011CNha8iCJcU1wXNR6q4V8w",
          "start_char_index": 0,
          "type": "char_location"
        }
      ],
      "text": "text",
      "type": "incomplete_text"
    }
  ],
  "input_transformations": []
}
```

## Example (Amazon Bedrock)

```bash
curl https://bedrock-mantle.$AWS_REGION.api.aws/anthropic/v1/messages \
    -H 'Content-Type: application/json' \
    -H 'anthropic-version: 2026-10-21' \
    --aws-sigv4 "aws:amz:$AWS_REGION:bedrock-mantle" \
    --user "$AWS_ACCESS_KEY_ID:$AWS_SECRET_ACCESS_KEY" \
    -H "x-amz-security-token: $AWS_SESSION_TOKEN" \
    --max-time 600 \
    -d '{
          "max_tokens": 1024,
          "messages": [
            {
              "content": "Hello, world",
              "role": "user"
            }
          ],
          "model": "anthropic.claude-opus-5-5",
          "stream": false,
          "system": [
            {
              "text": "Today'\''s date is 2024-06-01.",
              "type": "text"
            }
          ],
          "thinking": {
            "type": "adaptive"
          },
          "tools": [
            {
              "input_schema": {
                "type": "object",
                "properties": {
                  "location": {
                    "description": "The city and state, e.g. San Francisco, CA",
                    "type": "string"
                  },
                  "unit": {
                    "description": "Unit for the output - one of (celsius, fahrenheit)",
                    "type": "string"
                  }
                },
                "required": [
                  "location"
                ]
              },
              "name": "name"
            }
          ]
        }'
```

## Example (Claude Platform on AWS)

```bash
curl https://aws-external-anthropic.$AWS_REGION.api.aws/v1/messages \
    -H 'Content-Type: application/json' \
    -H 'anthropic-version: 2026-10-21' \
    --aws-sigv4 "aws:amz:$AWS_REGION:aws-external-anthropic" \
    --user "$AWS_ACCESS_KEY_ID:$AWS_SECRET_ACCESS_KEY" \
    -H "x-amz-security-token: $AWS_SESSION_TOKEN" \
    -H "anthropic-workspace-id: $ANTHROPIC_AWS_WORKSPACE_ID" \
    --max-time 600 \
    -d '{
          "max_tokens": 1024,
          "messages": [
            {
              "content": "Hello, world",
              "role": "user"
            }
          ],
          "model": "claude-opus-5-5",
          "stream": false,
          "system": [
            {
              "text": "Today'\''s date is 2024-06-01.",
              "type": "text"
            }
          ],
          "thinking": {
            "type": "adaptive"
          },
          "tools": [
            {
              "input_schema": {
                "type": "object",
                "properties": {
                  "location": {
                    "description": "The city and state, e.g. San Francisco, CA",
                    "type": "string"
                  },
                  "unit": {
                    "description": "Unit for the output - one of (celsius, fahrenheit)",
                    "type": "string"
                  }
                },
                "required": [
                  "location"
                ]
              },
              "name": "name"
            }
          ]
        }'
```

## Example (Google Cloud, Anthropic managed)

```bash
curl https://claude.googleapis.com/v1/projects/$ANTHROPIC_GOOGLE_CLOUD_PROJECT/locations/global/workspaces/$ANTHROPIC_GOOGLE_CLOUD_WORKSPACE_ID/invoke/v1/messages \
    -H 'Content-Type: application/json' \
    -H 'anthropic-version: 2026-10-21' \
    -H "Authorization: Bearer $(gcloud auth application-default print-access-token)" \
    --max-time 600 \
    -d '{
          "max_tokens": 1024,
          "messages": [
            {
              "content": "Hello, world",
              "role": "user"
            }
          ],
          "model": "claude-opus-5-5",
          "stream": false,
          "system": [
            {
              "text": "Today'\''s date is 2024-06-01.",
              "type": "text"
            }
          ],
          "thinking": {
            "type": "adaptive"
          },
          "tools": [
            {
              "input_schema": {
                "type": "object",
                "properties": {
                  "location": {
                    "description": "The city and state, e.g. San Francisco, CA",
                    "type": "string"
                  },
                  "unit": {
                    "description": "Unit for the output - one of (celsius, fahrenheit)",
                    "type": "string"
                  }
                },
                "required": [
                  "location"
                ]
              },
              "name": "name"
            }
          ]
        }'
```

## Example (Microsoft Foundry)

```bash
curl https://$ANTHROPIC_FOUNDRY_RESOURCE.services.ai.azure.com/anthropic/v1/messages \
    -H 'Content-Type: application/json' \
    -H 'anthropic-version: 2026-10-21' \
    -H "api-key: $ANTHROPIC_FOUNDRY_API_KEY" \
    --max-time 600 \
    -d '{
          "max_tokens": 1024,
          "messages": [
            {
              "content": "Hello, world",
              "role": "user"
            }
          ],
          "model": "claude-opus-5-5",
          "stream": false,
          "system": [
            {
              "text": "Today'\''s date is 2024-06-01.",
              "type": "text"
            }
          ],
          "thinking": {
            "type": "adaptive"
          },
          "tools": [
            {
              "input_schema": {
                "type": "object",
                "properties": {
                  "location": {
                    "description": "The city and state, e.g. San Francisco, CA",
                    "type": "string"
                  },
                  "unit": {
                    "description": "Unit for the output - one of (celsius, fahrenheit)",
                    "type": "string"
                  }
                },
                "required": [
                  "location"
                ]
              },
              "name": "name"
            }
          ]
        }'
```

## Example (Google Cloud, Google managed)

```bash
curl https://aiplatform.googleapis.com/v1/projects/$ANTHROPIC_VERTEX_PROJECT_ID/locations/global/publishers/anthropic/models/claude-opus-5-5:rawPredict \
    -H 'Content-Type: application/json' \
    -H "Authorization: Bearer $(gcloud auth application-default print-access-token)" \
    --max-time 600 \
    -d '{
          "anthropic_version": "2026-10-21",
          "max_tokens": 1024,
          "messages": [
            {
              "content": "Hello, world",
              "role": "user"
            }
          ],
          "stream": false,
          "system": [
            {
              "text": "Today'\''s date is 2024-06-01.",
              "type": "text"
            }
          ],
          "thinking": {
            "type": "adaptive"
          },
          "tools": [
            {
              "input_schema": {
                "type": "object",
                "properties": {
                  "location": {
                    "description": "The city and state, e.g. San Francisco, CA",
                    "type": "string"
                  },
                  "unit": {
                    "description": "Unit for the output - one of (celsius, fahrenheit)",
                    "type": "string"
                  }
                },
                "required": [
                  "location"
                ]
              },
              "name": "name"
            }
          ]
        }'
```