---
title: Create a Message Batch
url: https://platform.claude.com/docs/en/api/beta/messages/batches/create
---

# Create a Message Batch

**POST** `/v1/messages/batches`

Send a batch of Message creation requests.

The Message Batches API can be used to process multiple Messages API requests at once. Once a Message Batch is created, it begins processing immediately. Batches can take up to 24 hours to complete.

Learn more about the Message Batches API in our [user guide](https://platform.claude.com/docs/en/build-with-claude/batch-processing?sdk=http)

## Headers

- `"anthropic-version": optional string`

  The version of the Claude API you want to use.

  Read more about versioning and our version history [here](https://platform.claude.com/docs/en/api/versioning?sdk=http).

- `"anthropic-beta": optional array of AnthropicBeta`

  Optional header to specify the beta version(s) you want to use.

  - `string`

  - `"computer-use-2024-10-22"`

  - `"computer-use-2025-01-24"`

  - `"output-128k-2025-02-19"`

  - `"mcp-client-2025-04-04"`

  - `"mcp-client-2025-11-20"`

  - `"dev-full-thinking-2025-05-14"`

  - `"interleaved-thinking-2025-05-14"`

  - `"code-execution-2025-05-22"`

  - `"context-1m-2025-08-07"`

  - `"context-management-2025-06-27"`

  - `"model-context-window-exceeded-2025-08-26"`

  - `"fast-mode-2026-02-01"`

  - `"output-300k-2026-03-24"`

  - `"user-profiles-2026-03-24"`

  - `"user-profiles-2026-08-18"`

  - `"user-profiles-2026-09-04"`

  - `"advisor-tool-2026-03-01"`

  - `"managed-agents-2026-04-01"`

  - `"dreaming-2026-04-21"`

  - `"thinking-token-count-2026-05-13"`

  - `"server-side-fallback-2026-06-01"`

  - `"server-side-fallback-2026-07-01"`

  - `"fallback-credit-2026-06-01"`

  - `"fallback-credit-2026-07-01"`

  - `"agent-memory-2026-07-22"`

  - `"mid-conversation-tool-changes-2026-07-01"`

  - `"compact-2026-01-12"`

  - `"computer-use-2025-11-24"`

  - `"mcp-tunnels-2026-06-22"`

  - `"structured-outputs-2025-11-13"`

  - `"task-budgets-2026-03-13"`

  - `"thinking-display-updates-2026-08-18"`

  - `"mid-conversation-output-config-2026-07-01"`

  - `"thinking-binding-controls-2026-08-01"`

  - `"mid-conversation-system-clear-at-2026-08-21"`

  - `"compact-2026-09-04"`

  - `"inline-tools-2026-09-15"`

  - `"mcp-client-2026-09-15"`

  - `"ce-plugins-2026-09-01"`

  - `"spend-limit-reads-2026-09-26"`

  - `"telemetry-destinations-2026-08-11"`

  - `"webhooks-2026-10-07"`

  - `"admin-user-sign-out-2026-10-08"`

  - `"message-threads-2026-08-12"`

  - `"analytics-usage-cost-2026-08-24"`

  - `"experimental-claude-tag-2026-10-21"`

  - `"admin-ip-allowlist-2026-10-22"`

  - `"ce-claude-code-managed-settings-2026-10-06"`

  - `"ce-connectors-2026-09-16"`

  - `"ce-project-tags-2026-10-09"`

  - `"efs-2026-10-01"`

  - `"google-managed-data-controls-2026-09-01"`

  - `"mcp-client-2026-11-21"`

  - `"platform-efs-attestation-2026-11-05"`

  - `"resumption-2026-10-08"`

  - `"thinking-display-titles-2026-12-01"`

  - `"user-profiles-billing-2026-10-01"`

- `"anthropic-user-profile-id": optional string`

  The user profile ID to attribute the requests in this batch to. Use when acting on behalf of a party other than your organization. Applies to every request in the batch; an individual request whose `user_profile_id` body field conflicts with this header is errored.

- `"anthropic-workspace-id": optional string`

  Optional header to select the Workspace for this request. The value is a Workspace ID (for example, `wrkspc_011CZkZaBF1tNoB5wlCeusgy`).

  Only needed for credentials that can act on more than one Workspace. A credential that belongs to a specific Workspace may omit it; if sent, it must match that Workspace.

## Body parameters

- `requests: array of object`

  List of requests for prompt completion. Each is an individual request to create a Message.

  minItems: 1, maxItems: 100000

  - `custom_id: string`

    Developer-provided ID created for each request in a Message Batch. Useful for matching results to requests, as results may be given out of request order.

    Must be unique for each request within the Message Batch.

    minLength: 1, maxLength: 64, pattern: ^[a-zA-Z0-9_-]{1,64}$

  - `params: object`

    Messages API creation parameters for the individual request.

    See the [Messages API reference](https://platform.claude.com/docs/en/api/messages?sdk=http) for full documentation on available parameters.

    - `max_tokens: number`

      The maximum number of tokens to generate before stopping.

      Note that our models may stop _before_ reaching this maximum. The limit applies to each call to the requested model. A request that uses server tools can call the model more than once, so `usage.output_tokens` can exceed `max_tokens`.

      Set to `0` to populate the [prompt cache](https://platform.claude.com/docs/en/build-with-claude/prompt-caching?sdk=http#pre-warming-the-cache) without generating a response.

      Different models have different maximum values for this parameter.  See [models](https://platform.claude.com/docs/en/about-claude/models/overview?sdk=http) for details.

      minimum: 0

    - `messages: array of BetaMessageParam`

      Input messages.

      Our models are trained to operate on alternating `user` and `assistant` conversational turns. When creating a new `Message`, you specify the prior conversational turns with the `messages` parameter, and the model then generates the next `Message` in the conversation. Consecutive `user` or `assistant` turns in your request will be combined into a single turn.

      Each input message must be an object with a `role` and `content`. You can specify a single `user`-role message, or you can include multiple `user` and `assistant` messages.

      If the final message uses the `assistant` role, the response content will continue immediately from the content in that message. This can be used to constrain part of the model's response. This is called prefill. On models that don't support prefill, creating a message that ends with a partial `assistant` response returns a 400 error. See [Prefill not supported](https://platform.claude.com/docs/en/api/errors?sdk=http#prefill-not-supported).

      Example with a single `user` message:

      ```json
      [{"role": "user", "content": "Hello, Claude"}]
      ```

      Example with multiple conversational turns:

      ```json
      [
        {"role": "user", "content": "Hello there."},
        {"role": "assistant", "content": "Hi, I'm Claude. How can I help you?"},
        {"role": "user", "content": "Can you explain LLMs in plain English?"},
      ]
      ```

      Example with a partially-filled response from Claude, for models that support prefill:

      ```json
      [
        {"role": "user", "content": "What's the Greek name for Sun? (A) Sol (B) Helios (C) Sun"},
        {"role": "assistant", "content": "The best answer is ("},
      ]
      ```

      Each input message `content` may be either a single `string` or an array of content blocks, where each block has a specific `type`. Using a `string` for `content` is shorthand for an array of one content block of type `"text"`. The following input messages are equivalent:

      ```json
      {"role": "user", "content": "Hello, Claude"}
      ```

      ```json
      {"role": "user", "content": [{"type": "text", "text": "Hello, Claude"}]}
      ```

      See [input examples](https://platform.claude.com/docs/en/build-with-claude/working-with-messages?sdk=http).

      Note that if you want to include a [system prompt](https://platform.claude.com/docs/en/build-with-claude/prompt-engineering/claude-prompting-best-practices?sdk=http#give-claude-a-role), you can use the top-level `system` parameter.

      There is a limit of 100,000 messages in a single request.

      - `BetaUserMessageParam object`

        - `content: BetaMessageContentParam`

          - `string`

          - `array of BetaContentBlockParam`

            - `BetaTextBlockParam object`

              - `type: "text"`

              - `text: string`

                minLength: 1

              - `cache_control: optional BetaCacheControlEphemeral or null`

                Create a cache control breakpoint at this content block.

                - `type: "ephemeral"`

                - `ttl: optional "5m" or "1h"`

                  The time-to-live for the cache control breakpoint.

                  This may be one the following values:

                  - `5m`: 5 minutes
                  - `1h`: 1 hour

                  Defaults to `5m`. See [prompt caching pricing](https://platform.claude.com/docs/en/build-with-claude/prompt-caching?sdk=http) for details.

                  - `"5m"`

                  - `"1h"`

              - `citations: optional array of BetaTextCitationParam or null`

                - `BetaCitationCharLocationParam object`

                  - `type: "char_location"`

                  - `cited_text: string`

                  - `document_index: number`

                    minimum: 0

                  - `document_title: string or null`

                    minLength: 1, maxLength: 500

                  - `end_char_index: number`

                  - `start_char_index: number`

                    minimum: 0

                - `BetaCitationPageLocationParam object`

                  - `type: "page_location"`

                  - `cited_text: string`

                  - `document_index: number`

                    minimum: 0

                  - `document_title: string or null`

                    minLength: 1, maxLength: 500

                  - `end_page_number: number`

                  - `start_page_number: number`

                    minimum: 1

                - `BetaCitationContentBlockLocationParam object`

                  - `type: "content_block_location"`

                  - `cited_text: string`

                    The full text of the cited block range, concatenated.

                    Always equals the contents of `content[start_block_index:end_block_index]` joined together. The text block is the minimal citable unit; this field is never a substring of a single block. Not counted toward output tokens, and not counted toward input tokens when sent back in subsequent turns.

                  - `document_index: number`

                    minimum: 0

                  - `document_title: string or null`

                    minLength: 1, maxLength: 500

                  - `end_block_index: number`

                    Exclusive 0-based end index of the cited block range in the source's `content` array.

                    Always greater than `start_block_index`; a single-block citation has `end_block_index = start_block_index + 1`.

                  - `start_block_index: number`

                    0-based index of the first cited block in the source's `content` array.

                    minimum: 0

                - `BetaCitationWebSearchResultLocationParam object`

                  - `type: "web_search_result_location"`

                  - `cited_text: string`

                  - `encrypted_index: string`

                  - `title: string or null`

                    minLength: 1, maxLength: 512

                  - `url: string`

                    minLength: 1

                - `BetaCitationSearchResultLocationParam object`

                  - `type: "search_result_location"`

                  - `cited_text: string`

                    The full text of the cited block range, concatenated.

                    Always equals the contents of `content[start_block_index:end_block_index]` joined together. The text block is the minimal citable unit; this field is never a substring of a single block. Not counted toward output tokens, and not counted toward input tokens when sent back in subsequent turns.

                  - `end_block_index: number`

                    Exclusive 0-based end index of the cited block range in the source's `content` array.

                    Always greater than `start_block_index`; a single-block citation has `end_block_index = start_block_index + 1`.

                  - `search_result_index: number`

                    0-based index of the cited search result among all `search_result` content blocks in the request, in the order they appear across messages and tool results.

                    Counted separately from `document_index`; server-side web search results are not included in this count.

                    minimum: 0

                  - `source: string`

                  - `start_block_index: number`

                    0-based index of the first cited block in the source's `content` array.

                    minimum: 0

                  - `title: string or null`

            - `BetaImageBlockParam object`

              - `type: "image"`

              - `source: BetaBase64ImageSource or BetaURLImageSource or BetaFileImageSource`

                - `BetaBase64ImageSource object`

                  - `type: "base64"`

                  - `data: string`

                    format: byte

                  - `media_type: "image/jpeg" or "image/png" or "image/gif" or "image/webp"`

                    - `"image/jpeg"`

                    - `"image/png"`

                    - `"image/gif"`

                    - `"image/webp"`

                - `BetaURLImageSource object`

                  - `type: "url"`

                  - `url: string`

                - `BetaFileImageSource object`

                  - `type: "file"`

                  - `file_id: string`

              - `cache_control: optional BetaCacheControlEphemeral or null`

                Create a cache control breakpoint at this content block.

              - `transformations: optional BetaImageTransformationsParam or null`

                Configures the transformations the server applies to this image before the model observes it. Each key names a condition the server transforms images for; its value selects the transformation applied. Omitted keys keep their default behavior, and an empty object is equivalent to omitting the field.

                - `oversized_image: optional "downsize" or "error"`

                  What the server does when this image exceeds the model's maximum image size. `"downsize"` (the default) scales the image down to fit, which changes the dimensions the model observes without telling you. `"error"` instead rejects the request with a 400 error naming the image's dimensions and the largest dimensions that fit, so you can scale the image deliberately — your image is never silently scaled down.

                  - `"downsize"`

                  - `"error"`

            - `BetaRequestDocumentBlock object`

              - `type: "document"`

              - `source: BetaBase64PDFSource or BetaPlainTextSource or BetaContentBlockSource or 2 more`

                - `BetaBase64PDFSource object`

                  - `type: "base64"`

                  - `data: string`

                    format: byte

                  - `media_type: "application/pdf"`

                - `BetaPlainTextSource object`

                  - `type: "text"`

                  - `data: string`

                  - `media_type: "text/plain"`

                - `BetaContentBlockSource object`

                  - `type: "content"`

                  - `content: string or array of BetaContentBlockSourceContent`

                    - `string`

                    - `BetaContentBlockSourceContent = array of BetaContentBlockSourceContent`

                      - `BetaTextBlockParam object`

                      - `BetaImageBlockParam object`

                - `BetaURLPDFSource object`

                  - `type: "url"`

                  - `url: string`

                - `BetaFileDocumentSource object`

                  - `type: "file"`

                  - `file_id: string`

              - `cache_control: optional BetaCacheControlEphemeral or null`

                Create a cache control breakpoint at this content block.

              - `citations: optional BetaCitationsConfigParam or null`

                - `enabled: optional boolean`

              - `context: optional string or null`

                minLength: 1

              - `title: optional string or null`

                minLength: 1, maxLength: 500

            - `BetaSearchResultBlockParam object`

              - `type: "search_result"`

              - `content: array of BetaTextBlockParam`

                - `type: "text"`

                - `text: string`

                  minLength: 1

                - `cache_control: optional BetaCacheControlEphemeral or null`

                  Create a cache control breakpoint at this content block.

                - `citations: optional array of BetaTextCitationParam or null`

              - `source: string`

              - `title: string`

              - `cache_control: optional BetaCacheControlEphemeral or null`

                Create a cache control breakpoint at this content block.

              - `citations: optional BetaCitationsConfigParam`

            - `BetaThinkingBlockParam object`

              - `type: "thinking"`

              - `signature: string`

                The `signature` value of this thinking block, exactly as returned by the API in a previous response. Used to verify that the block was generated by Claude.

                Thinking blocks must be passed back unmodified and in their original order; a modified block results in a 400 `invalid_request_error`.

              - `thinking: string`

                The `thinking` text of this block as returned by the API.

            - `BetaRedactedThinkingBlockParam object`

              - `type: "redacted_thinking"`

              - `data: string`

                The `data` value of this redacted thinking block, exactly as returned by the API in a previous response. Opaque and encrypted; pass it back unchanged.

            - `BetaToolUseBlockParam object`

              - `type: "tool_use"`

              - `id: string`

                pattern: ^[a-zA-Z0-9_-]+$

              - `input: map[unknown]`

              - `name: string`

                minLength: 1, maxLength: 200

              - `cache_control: optional BetaCacheControlEphemeral or null`

                Create a cache control breakpoint at this content block.

              - `caller: optional BetaDirectCaller or BetaServerToolCaller or BetaServerToolCaller20260120`

                - `BetaDirectCaller object`

                  Tool invocation directly from the model.

                  - `type: "direct"`

                - `BetaServerToolCaller object`

                  Tool invocation generated by a server-side tool.

                  - `type: "code_execution_20250825"`

                  - `tool_id: string`

                    pattern: ^srvtoolu_[a-zA-Z0-9_]+$

                - `BetaServerToolCaller20260120 object`

                  - `type: "code_execution_20260120"`

                  - `tool_id: string`

                    pattern: ^srvtoolu_[a-zA-Z0-9_]+$

              - `toolset_name: optional string or null`

                For a toolset member tool_use, the toolset family this member belongs to.

                minLength: 1, maxLength: 64, pattern: ^[a-zA-Z0-9_-]+$

            - `BetaToolResultBlockParam object`

              - `type: "tool_result"`

              - `tool_use_id: string`

                pattern: ^[a-zA-Z0-9_-]+$

              - `cache_control: optional BetaCacheControlEphemeral or null`

                Create a cache control breakpoint at this content block.

              - `content: optional string or array of BetaTextBlockParam or BetaImageBlockParam or BetaSearchResultBlockParam or 3 more`

                - `string`

                - `array of BetaTextBlockParam or BetaImageBlockParam or BetaSearchResultBlockParam or 3 more`

                  - `BetaTextBlockParam object`

                  - `BetaImageBlockParam object`

                  - `BetaSearchResultBlockParam object`

                  - `BetaRequestDocumentBlock object`

                  - `BetaToolReferenceBlockParam object`

                    Tool reference block that can be included in tool_result content.

                    - `type: "tool_reference"`

                    - `tool_name: string`

                      minLength: 1, maxLength: 256, pattern: ^[a-zA-Z0-9_-]{1,256}$

                    - `cache_control: optional BetaCacheControlEphemeral or null`

                      Create a cache control breakpoint at this content block.

                  - `BetaBrowserStateBlockParam object`

                    The caller's browser state after a browser toolset member call —
                    the full inventory of open tabs, which tab is active, and any side
                    effects (tabs opened, download state changes) the call produced.

                    At most one per `tool_result`, only on a non-error result answering a
                    browser toolset member `tool_use`. The server renders the
                    model-visible text from it; the model never sees the raw fields.

                    - `type: "browser_state"`

                    - `tabs: array of BetaBrowserStateTabEntry`

                      All tabs open in the browser after this call — the full inventory, not a delta. May be empty. Whenever non-empty, exactly one entry carries `active: true`.

                      maxItems: 100

                      - `tab_id: string`

                        The caller-assigned identifier for this tab, unique within the inventory.

                        minLength: 1, maxLength: 4096, pattern: ^[^\x00-\x1f\x7f-\x9f\u2028\u2029]*$

                      - `title: string`

                        The title of the page the tab is showing. May be empty.

                        maxLength: 4096, pattern: ^[^\x00-\x1f\x7f-\x9f\u2028\u2029]*$

                      - `url: string`

                        The URL of the page the tab is showing. May be empty.

                        maxLength: 4096, pattern: ^[^\x00-\x1f\x7f-\x9f\u2028\u2029]*$

                      - `active: optional boolean`

                        Whether this tab is the active tab after this call. Whenever `tabs` is non-empty, exactly one entry is marked `active: true`.

                    - `cache_control: optional BetaCacheControlEphemeral or null`

                      Create a cache control breakpoint at this content block.

                    - `state_changes: optional array of BetaBrowserStateChange or null`

                      Tabs opened and download state changes during this call. "Nothing to report" is expressed by omitting the field, never by an empty list.

                      minItems: 1, maxItems: 200

                      - `BetaBrowserStateChangeTabOpened object`

                        A tab this call's execution opened that remains open at its end —
                        the creation delta of the `tabs` inventory, not an event log.

                        Carries only the `tab_id`; the tab's `title` and `url` live on its
                        `tabs` entry, which must include the same `tab_id`. A tab opened
                        during a failed call gets no deferred `tab_opened`; it simply appears
                        in the next result's `tabs` inventory.

                        - `type: "tab_opened"`

                        - `tab_id: string`

                          The `tab_id` of the opened tab, present in `tabs`.

                          minLength: 1, maxLength: 4096, pattern: ^[^\x00-\x1f\x7f-\x9f\u2028\u2029]*$

                      - `BetaBrowserStateChangeDownloadStarted object`

                        A file download that started during this call.

                        - `type: "download_started"`

                        - `download_id: string`

                          The caller-assigned identifier for this download, stable across the state changes reporting it.

                          minLength: 1, maxLength: 4096, pattern: ^[^\x00-\x1f\x7f-\x9f\u2028\u2029]*$

                        - `url: string`

                          The final post-redirect URL the download was served from.

                          maxLength: 4096, pattern: ^[^\x00-\x1f\x7f-\x9f\u2028\u2029]*$

                      - `BetaBrowserStateChangeDownloadCompleted object`

                        A file download that finished during this call, reported with the
                        same `download_id` as its `download_started` — or without a prior
                        `download_started`, when the download finished during the call that
                        started it (at most one state change per `download_id` per result).

                        - `type: "download_completed"`

                        - `download_id: string`

                          The caller-assigned identifier for this download, stable across the state changes reporting it.

                          minLength: 1, maxLength: 4096, pattern: ^[^\x00-\x1f\x7f-\x9f\u2028\u2029]*$

                        - `url: string`

                          The final post-redirect URL the download was served from.

                          maxLength: 4096, pattern: ^[^\x00-\x1f\x7f-\x9f\u2028\u2029]*$

                        - `path: optional string or null`

                          Where the executor saved the file, on the executor's filesystem. Only included when another tool in the same environment can read the file at that path.

                          maxLength: 4096, pattern: ^[^\x00-\x1f\x7f-\x9f\u2028\u2029]*$

                        - `size_bytes: optional number or null`

                          The completed download's size.

                          minimum: 0

                      - `BetaBrowserStateChangeDownloadFailed object`

                        A file download that failed — or was cancelled — during this call.

                        - `type: "download_failed"`

                        - `download_id: string`

                          The caller-assigned identifier for this download, stable across the state changes reporting it.

                          minLength: 1, maxLength: 4096, pattern: ^[^\x00-\x1f\x7f-\x9f\u2028\u2029]*$

                        - `url: string`

                          The final post-redirect URL the download was served from.

                          maxLength: 4096, pattern: ^[^\x00-\x1f\x7f-\x9f\u2028\u2029]*$

                        - `error: optional string or null`

                          The failure or cancellation detail, when known.

                          maxLength: 4096, pattern: ^[^\x00-\x1f\x7f-\x9f\u2028\u2029]*$

              - `is_error: optional boolean`

              - `status: optional "running" or "completed" or "failed"`

                The state of the tool call after this result. `running` keeps the call open, so that later `user` messages can send more results for it. `running` works only for a call to a custom tool that the request defines, and only when the model made that call directly, not from code execution. The request must then declare the `wait_20261101` tool. `completed` and `failed` end the call, and `failed` means the same as `is_error: true`. `status` and `is_error` cannot be sent together. Without `status`, the call ends as `failed` if `is_error` is true, and as `completed` otherwise.

                - `"running"`

                - `"completed"`

                - `"failed"`

              - `toolset_name: optional string or null`

                For a toolset member tool_result, the toolset family of the paired tool_use.

                minLength: 1, maxLength: 64, pattern: ^[a-zA-Z0-9_-]+$

            - `BetaServerToolUseBlockParam object`

              - `type: "server_tool_use"`

              - `id: string`

                pattern: ^srvtoolu_[a-zA-Z0-9_]+$

              - `input: map[unknown]`

              - `name: "advisor" or "web_search" or "web_fetch" or 5 more`

                - `"advisor"`

                - `"web_search"`

                - `"web_fetch"`

                - `"code_execution"`

                - `"bash_code_execution"`

                - `"text_editor_code_execution"`

                - `"tool_search_tool_regex"`

                - `"tool_search_tool_bm25"`

              - `cache_control: optional BetaCacheControlEphemeral or null`

                Create a cache control breakpoint at this content block.

              - `caller: optional BetaDirectCaller or BetaServerToolCaller or BetaServerToolCaller20260120`

                - `BetaDirectCaller object`

                  Tool invocation directly from the model.

                - `BetaServerToolCaller object`

                  Tool invocation generated by a server-side tool.

                - `BetaServerToolCaller20260120 object`

            - `BetaWebSearchToolResultBlockParam object`

              - `type: "web_search_tool_result"`

              - `content: BetaWebSearchToolResultBlockParamContent`

                - `ResultBlock = array of BetaWebSearchResultBlockParam`

                  - `type: "web_search_result"`

                  - `encrypted_content: string`

                  - `title: string`

                  - `url: string`

                  - `page_age: optional string or null`

                - `BetaWebSearchToolRequestErrorObject object`

                  - `type: "web_search_tool_result_error"`

                  - `error_code: BetaWebSearchToolResultErrorCode`

                    - `"invalid_tool_input"`

                    - `"unavailable"`

                    - `"max_uses_exceeded"`

                    - `"too_many_requests"`

                    - `"query_too_long"`

                    - `"request_too_large"`

              - `tool_use_id: string`

                pattern: ^srvtoolu_[a-zA-Z0-9_]+$

              - `cache_control: optional BetaCacheControlEphemeral or null`

                Create a cache control breakpoint at this content block.

              - `caller: optional BetaDirectCaller or BetaServerToolCaller or BetaServerToolCaller20260120`

                - `BetaDirectCaller object`

                  Tool invocation directly from the model.

                - `BetaServerToolCaller object`

                  Tool invocation generated by a server-side tool.

                - `BetaServerToolCaller20260120 object`

            - `BetaWebFetchToolResultBlockParam object`

              - `type: "web_fetch_tool_result"`

              - `content: BetaWebFetchToolResultErrorBlockParam or BetaWebFetchBlockParam`

                - `BetaWebFetchToolResultErrorBlockParam object`

                  - `type: "web_fetch_tool_result_error"`

                  - `error_code: BetaWebFetchToolResultErrorCode`

                    - `"invalid_tool_input"`

                    - `"url_too_long"`

                    - `"url_not_allowed"`

                    - `"url_not_in_prior_context"`

                    - `"url_not_accessible"`

                    - `"unsupported_content_type"`

                    - `"too_many_requests"`

                    - `"max_uses_exceeded"`

                    - `"unavailable"`

                    - `"content_too_large"`

                - `BetaWebFetchBlockParam object`

                  - `type: "web_fetch_result"`

                  - `content: BetaRequestDocumentBlock`

                  - `url: string`

                    Fetched content URL

                  - `retrieved_at: optional string or null`

                    ISO 8601 timestamp when the content was retrieved

              - `tool_use_id: string`

                pattern: ^srvtoolu_[a-zA-Z0-9_]+$

              - `cache_control: optional BetaCacheControlEphemeral or null`

                Create a cache control breakpoint at this content block.

              - `caller: optional BetaDirectCaller or BetaServerToolCaller or BetaServerToolCaller20260120`

                - `BetaDirectCaller object`

                  Tool invocation directly from the model.

                - `BetaServerToolCaller object`

                  Tool invocation generated by a server-side tool.

                - `BetaServerToolCaller20260120 object`

            - `BetaAdvisorToolResultBlockParam object`

              - `type: "advisor_tool_result"`

              - `content: BetaAdvisorToolResultErrorParam or BetaAdvisorResultBlockParam or BetaAdvisorRedactedResultBlockParam`

                - `BetaAdvisorToolResultErrorParam object`

                  - `type: "advisor_tool_result_error"`

                  - `error_code: "max_uses_exceeded" or "prompt_too_long" or "too_many_requests" or 4 more`

                    - `"max_uses_exceeded"`

                    - `"prompt_too_long"`

                    - `"too_many_requests"`

                    - `"overloaded"`

                    - `"unavailable"`

                    - `"execution_time_exceeded"`

                    - `"model_not_found"`

                - `BetaAdvisorResultBlockParam object`

                  - `type: "advisor_result"`

                  - `text: string`

                  - `stop_reason: optional string or null`

                - `BetaAdvisorRedactedResultBlockParam object`

                  - `type: "advisor_redacted_result"`

                  - `encrypted_content: string`

                    Opaque blob produced by a prior response; must be round-tripped verbatim.

                  - `stop_reason: optional string or null`

              - `tool_use_id: string`

                pattern: ^srvtoolu_[a-zA-Z0-9_]+$

              - `cache_control: optional BetaCacheControlEphemeral or null`

                Create a cache control breakpoint at this content block.

            - `BetaCodeExecutionToolResultBlockParam object`

              - `type: "code_execution_tool_result"`

              - `content: BetaCodeExecutionToolResultBlockParamContent`

                - `BetaCodeExecutionToolResultErrorParam object`

                  - `type: "code_execution_tool_result_error"`

                  - `error_code: BetaCodeExecutionToolResultErrorCode`

                    - `"invalid_tool_input"`

                    - `"unavailable"`

                    - `"too_many_requests"`

                    - `"execution_time_exceeded"`

                - `BetaCodeExecutionResultBlockParam object`

                  - `type: "code_execution_result"`

                  - `content: array of BetaCodeExecutionOutputBlockParam`

                    - `type: "code_execution_output"`

                    - `file_id: string`

                  - `return_code: number`

                  - `stderr: string`

                  - `stdout: string`

                - `BetaEncryptedCodeExecutionResultBlockParam object`

                  The output and exit code of Python code that Claude ran with the code execution tool, with standard output in encrypted form, sent back in a later request.

                  - `type: "encrypted_code_execution_result"`

                  - `content: array of BetaCodeExecutionOutputBlockParam`

                    - `type: "code_execution_output"`

                    - `file_id: string`

                  - `encrypted_stdout: string`

                  - `return_code: number`

                  - `stderr: string`

              - `tool_use_id: string`

                pattern: ^srvtoolu_[a-zA-Z0-9_]+$

              - `cache_control: optional BetaCacheControlEphemeral or null`

                Create a cache control breakpoint at this content block.

            - `BetaBashCodeExecutionToolResultBlockParam object`

              - `type: "bash_code_execution_tool_result"`

              - `content: BetaBashCodeExecutionToolResultErrorParam or BetaBashCodeExecutionResultBlockParam`

                - `BetaBashCodeExecutionToolResultErrorParam object`

                  - `type: "bash_code_execution_tool_result_error"`

                  - `error_code: "invalid_tool_input" or "unavailable" or "too_many_requests" or 2 more`

                    - `"invalid_tool_input"`

                    - `"unavailable"`

                    - `"too_many_requests"`

                    - `"execution_time_exceeded"`

                    - `"output_file_too_large"`

                - `BetaBashCodeExecutionResultBlockParam object`

                  - `type: "bash_code_execution_result"`

                  - `content: array of BetaBashCodeExecutionOutputBlockParam`

                    - `type: "bash_code_execution_output"`

                    - `file_id: string`

                  - `return_code: number`

                  - `stderr: string`

                  - `stdout: string`

              - `tool_use_id: string`

                pattern: ^srvtoolu_[a-zA-Z0-9_]+$

              - `cache_control: optional BetaCacheControlEphemeral or null`

                Create a cache control breakpoint at this content block.

            - `BetaTextEditorCodeExecutionToolResultBlockParam object`

              - `type: "text_editor_code_execution_tool_result"`

              - `content: BetaTextEditorCodeExecutionToolResultErrorParam or BetaTextEditorCodeExecutionViewResultBlockParam or BetaTextEditorCodeExecutionCreateResultBlockParam or BetaTextEditorCodeExecutionStrReplaceResultBlockParam`

                - `BetaTextEditorCodeExecutionToolResultErrorParam object`

                  - `type: "text_editor_code_execution_tool_result_error"`

                  - `error_code: "invalid_tool_input" or "unavailable" or "too_many_requests" or 2 more`

                    - `"invalid_tool_input"`

                    - `"unavailable"`

                    - `"too_many_requests"`

                    - `"execution_time_exceeded"`

                    - `"file_not_found"`

                  - `error_message: optional string or null`

                - `BetaTextEditorCodeExecutionViewResultBlockParam object`

                  - `type: "text_editor_code_execution_view_result"`

                  - `content: string`

                  - `file_type: "text" or "image" or "pdf"`

                    - `"text"`

                    - `"image"`

                    - `"pdf"`

                  - `num_lines: optional number or null`

                  - `start_line: optional number or null`

                  - `total_lines: optional number or null`

                - `BetaTextEditorCodeExecutionCreateResultBlockParam object`

                  - `type: "text_editor_code_execution_create_result"`

                  - `is_file_update: boolean`

                - `BetaTextEditorCodeExecutionStrReplaceResultBlockParam object`

                  - `type: "text_editor_code_execution_str_replace_result"`

                  - `lines: optional array of string or null`

                  - `new_lines: optional number or null`

                  - `new_start: optional number or null`

                  - `old_lines: optional number or null`

                  - `old_start: optional number or null`

              - `tool_use_id: string`

                pattern: ^srvtoolu_[a-zA-Z0-9_]+$

              - `cache_control: optional BetaCacheControlEphemeral or null`

                Create a cache control breakpoint at this content block.

            - `BetaToolSearchToolResultBlockParam object`

              - `type: "tool_search_tool_result"`

              - `content: BetaToolSearchToolResultErrorParam or BetaToolSearchToolSearchResultBlockParam`

                - `BetaToolSearchToolResultErrorParam object`

                  - `type: "tool_search_tool_result_error"`

                  - `error_code: "invalid_tool_input" or "unavailable" or "too_many_requests" or "execution_time_exceeded"`

                    - `"invalid_tool_input"`

                    - `"unavailable"`

                    - `"too_many_requests"`

                    - `"execution_time_exceeded"`

                  - `error_message: optional string or null`

                - `BetaToolSearchToolSearchResultBlockParam object`

                  - `type: "tool_search_tool_search_result"`

                  - `tool_references: array of BetaToolReferenceBlockParam`

                    - `type: "tool_reference"`

                    - `tool_name: string`

                      minLength: 1, maxLength: 256, pattern: ^[a-zA-Z0-9_-]{1,256}$

                    - `cache_control: optional BetaCacheControlEphemeral or null`

                      Create a cache control breakpoint at this content block.

              - `tool_use_id: string`

                pattern: ^srvtoolu_[a-zA-Z0-9_]+$

              - `cache_control: optional BetaCacheControlEphemeral or null`

                Create a cache control breakpoint at this content block.

            - `BetaMCPToolUseBlockParam object`

              - `type: "mcp_tool_use"`

              - `id: string`

                pattern: ^[a-zA-Z0-9_-]+$

              - `input: map[unknown]`

              - `name: string`

              - `server_name: string`

                The name of the MCP server

              - `cache_control: optional BetaCacheControlEphemeral or null`

                Create a cache control breakpoint at this content block.

            - `BetaRequestMCPToolResultBlockParam object`

              - `type: "mcp_tool_result"`

              - `tool_use_id: string`

                pattern: ^[a-zA-Z0-9_-]+$

              - `cache_control: optional BetaCacheControlEphemeral or null`

                Create a cache control breakpoint at this content block.

              - `content: optional string or array of BetaMCPToolResultContentParam`

                - `string`

                - `BetaMCPToolResultBlockParamContent = array of BetaMCPToolResultContentParam`

                  - `BetaTextBlockParam object`

                  - `BetaMCPToolResultImageBlockParam object`

                    An image from an MCP tool's result, sent back from an earlier response.

                    - `type: "image"`

                    - `source: BetaBase64ImageSource`

                      The image's media type and base64 data.

                      - `BetaBase64ImageSource object`

                    - `transformations: optional BetaImageTransformationsParam or null`

                      Configures the transformations the server applies to this image before the model observes it.

              - `is_error: optional boolean`

            - `BetaContainerUploadBlockParam object`

              A content block that represents a file to be uploaded to the container
              Files uploaded via this block will be available in the container's input directory.

              - `type: "container_upload"`

              - `file_id: string`

              - `cache_control: optional BetaCacheControlEphemeral or null`

                Create a cache control breakpoint at this content block.

            - `BetaCompactionBlockParam object`

              A compaction block containing summary of previous context.

              Users should round-trip these blocks from responses to subsequent requests
              to maintain context across compaction boundaries.

              When content is None, the block represents a failed compaction. The server
              treats these as no-ops. Empty string content is not allowed.

              - `type: "compaction"`

              - `cache_control: optional BetaCacheControlEphemeral or null`

                Create a cache control breakpoint at this content block.

              - `content: optional string or null`

                Summary of previously compacted content, or null if compaction failed

              - `encrypted_content: optional string or null`

                Opaque metadata from prior compaction, to be round-tripped verbatim

              - `signature: optional string or null`

                The block's signature as returned, to be sent back verbatim

              - `tool_changes: optional array of BetaRequestToolAdditionBlock or BetaRequestToolRemovalBlock or null`

                The tool changes of the compacted range, as the server returned them on this block: the `tool_addition` and `tool_removal` entries that take the request's `tools` to the tool set in effect at the end of the range. Send them back unchanged with the block.

                - `BetaRequestToolAdditionBlock object`

                  Mid-conversation directive to make a tool available.

                  `tool` is a reference to a tool (or MCP toolset) declared in the
                  request's `tools`. Under the `inline-tools-2026-09-15` beta it may
                  instead be a reference to a tool defined earlier in `messages`, or a
                  `tool_definition` object that carries an inline tool definition in
                  `definition` (the same object a `tools` entry holds). An `mcp_toolset`
                  definition also requires `mcp-client-2026-09-15` or a later MCP beta. The tool is
                  offered to the model from this point in the conversation onward.

                  - `type: "tool_addition"`

                  - `tool: BetaToolChangeToolReference or BetaToolChangeMCPToolReference or BetaToolChangeMCPToolsetReference or BetaToolChangeToolDefinitionParam`

                    - `BetaToolChangeToolReference object`

                      Reference to a single tool, by the name the model uses to call it: a
                      tool declared in `tools` or defined by an earlier `tool_addition`
                      block. Does not accept the composed `{server}_{name}` form the server
                      assigns to MCP-resolved tools; use `mcp_tool_reference` or
                      `mcp_toolset_reference` for those.

                      - `type: "tool_reference"`

                      - `name: string`

                        pattern: ^[a-zA-Z0-9_-]{1,128}$

                    - `BetaToolChangeMCPToolReference object`

                      Reference to a single MCP tool by its server and remote name; the
                      same `server_name`/`name` pair `mcp_tool_use` carries.

                      - `type: "mcp_tool_reference"`

                      - `name: string`

                      - `server_name: string`

                    - `BetaToolChangeMCPToolsetReference object`

                      Reference to every tool in the named MCP server's toolset.

                      - `type: "mcp_toolset_reference"`

                      - `server_name: string`

                    - `BetaToolChangeToolDefinitionParam object`

                      A tool defined by value: `definition` is a `tools` entry (any kind
                      `tools` accepts, an MCP toolset included). An `mcp_toolset` given here
                      also requires `mcp-client-2026-09-15` or a later MCP beta.

                      - `type: "tool_definition"`

                      - `definition: BetaToolUnion`

                        - `BetaTool object`

                          - `type: optional "custom" or null`

                          - `input_schema: object`

                            [JSON schema](https://json-schema.org/draft/2020-12) for this tool's input.

                            This defines the shape of the `input` that your tool accepts and that the model will produce.

                            - `type: "object"`

                            - `properties: optional map[unknown] or null`

                            - `required: optional array of string or null`

                          - `name: string`

                            Name of the tool.

                            This is how the tool will be called by the model and in `tool_use` blocks.

                            minLength: 1, maxLength: 128, pattern: ^[a-zA-Z0-9_-]{1,128}$

                          - `allowed_callers: optional array of "direct" or "code_execution_20250825" or "code_execution_20260120" or "code_execution_20260521"`

                            - `"direct"`

                            - `"code_execution_20250825"`

                            - `"code_execution_20260120"`

                            - `"code_execution_20260521"`

                          - `cache_control: optional BetaCacheControlEphemeral or null`

                            Create a cache control breakpoint at this content block.

                          - `defer_loading: optional boolean`

                            If true, tool will not be included in initial system prompt. Only loaded when returned via tool_reference from tool search.

                          - `description: optional string`

                            Description of what this tool does.

                            Tool descriptions should be as detailed as possible. The more information that the model has about what the tool is and how to use it, the better it will perform. You can use natural language descriptions to reinforce important aspects of the tool input JSON schema.

                          - `eager_input_streaming: optional boolean or null`

                            Enable eager input streaming for this tool. When true, tool input parameters will be streamed incrementally as they are generated, and types will be inferred on-the-fly rather than buffering the full JSON output. When false, streaming is disabled for this tool even if the fine-grained-tool-streaming beta is active. When null (default), uses the default behavior based on beta headers.

                          - `input_examples: optional array of map[unknown]`

                          - `strict: optional boolean`

                            When true, guarantees schema validation on tool names and inputs

                        - `BetaToolBash20241022 object`

                          - `type: "bash_20241022"`

                          - `name: "bash"`

                            Name of the tool.

                            This is how the tool will be called by the model and in `tool_use` blocks.

                          - `allowed_callers: optional array of "direct" or "code_execution_20250825" or "code_execution_20260120" or "code_execution_20260521"`

                            - `"direct"`

                            - `"code_execution_20250825"`

                            - `"code_execution_20260120"`

                            - `"code_execution_20260521"`

                          - `cache_control: optional BetaCacheControlEphemeral or null`

                            Create a cache control breakpoint at this content block.

                          - `defer_loading: optional boolean`

                            If true, tool will not be included in initial system prompt. Only loaded when returned via tool_reference from tool search.

                          - `input_examples: optional array of map[unknown]`

                          - `strict: optional boolean`

                            When true, guarantees schema validation on tool names and inputs

                        - `BetaToolBash20250124 object`

                          - `type: "bash_20250124"`

                          - `name: "bash"`

                            Name of the tool.

                            This is how the tool will be called by the model and in `tool_use` blocks.

                          - `allowed_callers: optional array of "direct" or "code_execution_20250825" or "code_execution_20260120" or "code_execution_20260521"`

                            - `"direct"`

                            - `"code_execution_20250825"`

                            - `"code_execution_20260120"`

                            - `"code_execution_20260521"`

                          - `cache_control: optional BetaCacheControlEphemeral or null`

                            Create a cache control breakpoint at this content block.

                          - `defer_loading: optional boolean`

                            If true, tool will not be included in initial system prompt. Only loaded when returned via tool_reference from tool search.

                          - `input_examples: optional array of map[unknown]`

                          - `strict: optional boolean`

                            When true, guarantees schema validation on tool names and inputs

                        - `BetaCodeExecutionTool20250522 object`

                          - `type: "code_execution_20250522"`

                          - `name: "code_execution"`

                            Name of the tool.

                            This is how the tool will be called by the model and in `tool_use` blocks.

                          - `allowed_callers: optional array of "direct" or "code_execution_20250825" or "code_execution_20260120" or "code_execution_20260521"`

                            - `"direct"`

                            - `"code_execution_20250825"`

                            - `"code_execution_20260120"`

                            - `"code_execution_20260521"`

                          - `cache_control: optional BetaCacheControlEphemeral or null`

                            Create a cache control breakpoint at this content block.

                          - `defer_loading: optional boolean`

                            If true, tool will not be included in initial system prompt. Only loaded when returned via tool_reference from tool search.

                          - `strict: optional boolean`

                            When true, guarantees schema validation on tool names and inputs

                        - `BetaCodeExecutionTool20250825 object`

                          - `type: "code_execution_20250825"`

                          - `name: "code_execution"`

                            Name of the tool.

                            This is how the tool will be called by the model and in `tool_use` blocks.

                          - `allowed_callers: optional array of "direct" or "code_execution_20250825" or "code_execution_20260120" or "code_execution_20260521"`

                            - `"direct"`

                            - `"code_execution_20250825"`

                            - `"code_execution_20260120"`

                            - `"code_execution_20260521"`

                          - `cache_control: optional BetaCacheControlEphemeral or null`

                            Create a cache control breakpoint at this content block.

                          - `defer_loading: optional boolean`

                            If true, tool will not be included in initial system prompt. Only loaded when returned via tool_reference from tool search.

                          - `strict: optional boolean`

                            When true, guarantees schema validation on tool names and inputs

                        - `BetaCodeExecutionTool20260120 object`

                          A `tools` entry for the code execution tool, version `code_execution_20260120`. It adds REPL state persistence to version `code_execution_20250825`.

                          REPL state persistence applies with programmatic tool calling. With it, the Python interpreter state, such as variable bindings, persists across requests that reuse the container.

                          See the [code execution tool guide](https://platform.claude.com/docs/en/agents-and-tools/tool-use/code-execution-tool?sdk=http#tool-versions) to learn what each tool version adds.

                          - `type: "code_execution_20260120"`

                          - `name: "code_execution"`

                            Name of the tool.

                            This is how the tool will be called by the model and in `tool_use` blocks.

                          - `allowed_callers: optional array of "direct" or "code_execution_20250825" or "code_execution_20260120" or "code_execution_20260521"`

                            - `"direct"`

                            - `"code_execution_20250825"`

                            - `"code_execution_20260120"`

                            - `"code_execution_20260521"`

                          - `cache_control: optional BetaCacheControlEphemeral or null`

                            Create a cache control breakpoint at this content block.

                          - `defer_loading: optional boolean`

                            If true, tool will not be included in initial system prompt. Only loaded when returned via tool_reference from tool search.

                          - `strict: optional boolean`

                            When true, guarantees schema validation on tool names and inputs

                        - `BetaCodeExecutionTool20260521 object`

                          Code execution tool with REPL state persistence.

                          - `type: "code_execution_20260521"`

                          - `name: "code_execution"`

                            Name of the tool.

                            This is how the tool will be called by the model and in `tool_use` blocks.

                          - `allowed_callers: optional array of "direct" or "code_execution_20250825" or "code_execution_20260120" or "code_execution_20260521"`

                            - `"direct"`

                            - `"code_execution_20250825"`

                            - `"code_execution_20260120"`

                            - `"code_execution_20260521"`

                          - `cache_control: optional BetaCacheControlEphemeral or null`

                            Create a cache control breakpoint at this content block.

                          - `defer_loading: optional boolean`

                            If true, tool will not be included in initial system prompt. Only loaded when returned via tool_reference from tool search.

                          - `strict: optional boolean`

                            When true, guarantees schema validation on tool names and inputs

                        - `BetaBrowserToolset20260801 object`

                          The browser toolset: a single `tools[]` entry (carrying no
                          `name`) that declares the browser tool family. The model is served
                          the family's tool with any members disabled via `configs` removed
                          from its schema.

                          - `type: "browser_toolset_20260801"`

                          - `cache_control: optional BetaCacheControlEphemeral or null`

                            Create a cache control breakpoint at this content block.

                          - `configs: optional BetaBrowserToolsetConfigs or null`

                            Sparse per-member overrides, keyed by member name. Absent, null, and {} are equivalent; a member's defaults apply wherever its key is absent.

                            - `type: optional BetaBrowserTypeConfig or null`

                              `type`'s config overrides.

                              - `defer_loading: optional boolean or null`

                                Defer loading for this member. Must resolve to the same value on every enabled member of the toolset.

                              - `enabled: optional boolean or null`

                                Whether this member is offered to the model. Default is per member, per the toolset's documentation. A member whose enabled resolves false is withheld from the served schema.

                            - `close_tab: optional BetaBrowserCloseTabConfig or null`

                              `close_tab`'s config overrides.

                              - `defer_loading: optional boolean or null`

                                Defer loading for this member. Must resolve to the same value on every enabled member of the toolset.

                              - `enabled: optional boolean or null`

                                Whether this member is offered to the model. Default is per member, per the toolset's documentation. A member whose enabled resolves false is withheld from the served schema.

                            - `double_click: optional BetaBrowserDoubleClickConfig or null`

                              `double_click`'s config overrides.

                              - `defer_loading: optional boolean or null`

                                Defer loading for this member. Must resolve to the same value on every enabled member of the toolset.

                              - `enabled: optional boolean or null`

                                Whether this member is offered to the model. Default is per member, per the toolset's documentation. A member whose enabled resolves false is withheld from the served schema.

                            - `file_upload: optional BetaBrowserFileUploadConfig or null`

                              `file_upload`'s config overrides.

                              - `defer_loading: optional boolean or null`

                                Defer loading for this member. Must resolve to the same value on every enabled member of the toolset.

                              - `enabled: optional boolean or null`

                                Whether this member is offered to the model. Default is per member, per the toolset's documentation. A member whose enabled resolves false is withheld from the served schema.

                            - `find: optional BetaBrowserFindConfig or null`

                              `find`'s config overrides.

                              - `defer_loading: optional boolean or null`

                                Defer loading for this member. Must resolve to the same value on every enabled member of the toolset.

                              - `enabled: optional boolean or null`

                                Whether this member is offered to the model. Default is per member, per the toolset's documentation. A member whose enabled resolves false is withheld from the served schema.

                            - `form_input: optional BetaBrowserFormInputConfig or null`

                              `form_input`'s config overrides.

                              - `defer_loading: optional boolean or null`

                                Defer loading for this member. Must resolve to the same value on every enabled member of the toolset.

                              - `enabled: optional boolean or null`

                                Whether this member is offered to the model. Default is per member, per the toolset's documentation. A member whose enabled resolves false is withheld from the served schema.

                            - `get_page_text: optional BetaBrowserGetPageTextConfig or null`

                              `get_page_text`'s config overrides.

                              - `defer_loading: optional boolean or null`

                                Defer loading for this member. Must resolve to the same value on every enabled member of the toolset.

                              - `enabled: optional boolean or null`

                                Whether this member is offered to the model. Default is per member, per the toolset's documentation. A member whose enabled resolves false is withheld from the served schema.

                            - `hold_key: optional BetaBrowserHoldKeyConfig or null`

                              `hold_key`'s config overrides.

                              - `defer_loading: optional boolean or null`

                                Defer loading for this member. Must resolve to the same value on every enabled member of the toolset.

                              - `enabled: optional boolean or null`

                                Whether this member is offered to the model. Default is per member, per the toolset's documentation. A member whose enabled resolves false is withheld from the served schema.

                            - `hover: optional BetaBrowserHoverConfig or null`

                              `hover`'s config overrides.

                              - `defer_loading: optional boolean or null`

                                Defer loading for this member. Must resolve to the same value on every enabled member of the toolset.

                              - `enabled: optional boolean or null`

                                Whether this member is offered to the model. Default is per member, per the toolset's documentation. A member whose enabled resolves false is withheld from the served schema.

                            - `javascript_exec: optional BetaBrowserJavaScriptExecConfig or null`

                              `javascript_exec`'s config overrides.

                              - `defer_loading: optional boolean or null`

                                Defer loading for this member. Must resolve to the same value on every enabled member of the toolset.

                              - `enabled: optional boolean or null`

                                Whether this member is offered to the model. Default is per member, per the toolset's documentation. A member whose enabled resolves false is withheld from the served schema.

                            - `key: optional BetaBrowserKeyConfig or null`

                              `key`'s config overrides.

                              - `defer_loading: optional boolean or null`

                                Defer loading for this member. Must resolve to the same value on every enabled member of the toolset.

                              - `enabled: optional boolean or null`

                                Whether this member is offered to the model. Default is per member, per the toolset's documentation. A member whose enabled resolves false is withheld from the served schema.

                            - `left_click: optional BetaBrowserLeftClickConfig or null`

                              `left_click`'s config overrides.

                              - `defer_loading: optional boolean or null`

                                Defer loading for this member. Must resolve to the same value on every enabled member of the toolset.

                              - `enabled: optional boolean or null`

                                Whether this member is offered to the model. Default is per member, per the toolset's documentation. A member whose enabled resolves false is withheld from the served schema.

                            - `left_click_drag: optional BetaBrowserLeftClickDragConfig or null`

                              `left_click_drag`'s config overrides.

                              - `defer_loading: optional boolean or null`

                                Defer loading for this member. Must resolve to the same value on every enabled member of the toolset.

                              - `enabled: optional boolean or null`

                                Whether this member is offered to the model. Default is per member, per the toolset's documentation. A member whose enabled resolves false is withheld from the served schema.

                            - `left_mouse_down: optional BetaBrowserLeftMouseDownConfig or null`

                              `left_mouse_down`'s config overrides.

                              - `defer_loading: optional boolean or null`

                                Defer loading for this member. Must resolve to the same value on every enabled member of the toolset.

                              - `enabled: optional boolean or null`

                                Whether this member is offered to the model. Default is per member, per the toolset's documentation. A member whose enabled resolves false is withheld from the served schema.

                            - `left_mouse_up: optional BetaBrowserLeftMouseUpConfig or null`

                              `left_mouse_up`'s config overrides.

                              - `defer_loading: optional boolean or null`

                                Defer loading for this member. Must resolve to the same value on every enabled member of the toolset.

                              - `enabled: optional boolean or null`

                                Whether this member is offered to the model. Default is per member, per the toolset's documentation. A member whose enabled resolves false is withheld from the served schema.

                            - `list_tabs: optional BetaBrowserListTabsConfig or null`

                              `list_tabs`'s config overrides.

                              - `defer_loading: optional boolean or null`

                                Defer loading for this member. Must resolve to the same value on every enabled member of the toolset.

                              - `enabled: optional boolean or null`

                                Whether this member is offered to the model. Default is per member, per the toolset's documentation. A member whose enabled resolves false is withheld from the served schema.

                            - `middle_click: optional BetaBrowserMiddleClickConfig or null`

                              `middle_click`'s config overrides.

                              - `defer_loading: optional boolean or null`

                                Defer loading for this member. Must resolve to the same value on every enabled member of the toolset.

                              - `enabled: optional boolean or null`

                                Whether this member is offered to the model. Default is per member, per the toolset's documentation. A member whose enabled resolves false is withheld from the served schema.

                            - `mouse_move: optional BetaBrowserMouseMoveConfig or null`

                              `mouse_move`'s config overrides.

                              - `defer_loading: optional boolean or null`

                                Defer loading for this member. Must resolve to the same value on every enabled member of the toolset.

                              - `enabled: optional boolean or null`

                                Whether this member is offered to the model. Default is per member, per the toolset's documentation. A member whose enabled resolves false is withheld from the served schema.

                            - `navigate: optional BetaBrowserNavigateConfig or null`

                              `navigate`'s config overrides.

                              - `defer_loading: optional boolean or null`

                                Defer loading for this member. Must resolve to the same value on every enabled member of the toolset.

                              - `enabled: optional boolean or null`

                                Whether this member is offered to the model. Default is per member, per the toolset's documentation. A member whose enabled resolves false is withheld from the served schema.

                            - `new_tab: optional BetaBrowserNewTabConfig or null`

                              `new_tab`'s config overrides.

                              - `defer_loading: optional boolean or null`

                                Defer loading for this member. Must resolve to the same value on every enabled member of the toolset.

                              - `enabled: optional boolean or null`

                                Whether this member is offered to the model. Default is per member, per the toolset's documentation. A member whose enabled resolves false is withheld from the served schema.

                            - `read_console: optional BetaBrowserReadConsoleConfig or null`

                              `read_console`'s config overrides.

                              - `defer_loading: optional boolean or null`

                                Defer loading for this member. Must resolve to the same value on every enabled member of the toolset.

                              - `enabled: optional boolean or null`

                                Whether this member is offered to the model. Default is per member, per the toolset's documentation. A member whose enabled resolves false is withheld from the served schema.

                            - `read_network: optional BetaBrowserReadNetworkConfig or null`

                              `read_network`'s config overrides.

                              - `defer_loading: optional boolean or null`

                                Defer loading for this member. Must resolve to the same value on every enabled member of the toolset.

                              - `enabled: optional boolean or null`

                                Whether this member is offered to the model. Default is per member, per the toolset's documentation. A member whose enabled resolves false is withheld from the served schema.

                            - `read_page: optional BetaBrowserReadPageConfig or null`

                              `read_page`'s config overrides.

                              - `defer_loading: optional boolean or null`

                                Defer loading for this member. Must resolve to the same value on every enabled member of the toolset.

                              - `enabled: optional boolean or null`

                                Whether this member is offered to the model. Default is per member, per the toolset's documentation. A member whose enabled resolves false is withheld from the served schema.

                            - `right_click: optional BetaBrowserRightClickConfig or null`

                              `right_click`'s config overrides.

                              - `defer_loading: optional boolean or null`

                                Defer loading for this member. Must resolve to the same value on every enabled member of the toolset.

                              - `enabled: optional boolean or null`

                                Whether this member is offered to the model. Default is per member, per the toolset's documentation. A member whose enabled resolves false is withheld from the served schema.

                            - `screenshot: optional BetaBrowserScreenshotConfig or null`

                              `screenshot`'s config overrides.

                              - `defer_loading: optional boolean or null`

                                Defer loading for this member. Must resolve to the same value on every enabled member of the toolset.

                              - `enabled: optional boolean or null`

                                Whether this member is offered to the model. Default is per member, per the toolset's documentation. A member whose enabled resolves false is withheld from the served schema.

                            - `scroll: optional BetaBrowserScrollConfig or null`

                              `scroll`'s config overrides.

                              - `defer_loading: optional boolean or null`

                                Defer loading for this member. Must resolve to the same value on every enabled member of the toolset.

                              - `enabled: optional boolean or null`

                                Whether this member is offered to the model. Default is per member, per the toolset's documentation. A member whose enabled resolves false is withheld from the served schema.

                            - `scroll_to: optional BetaBrowserScrollToConfig or null`

                              `scroll_to`'s config overrides.

                              - `defer_loading: optional boolean or null`

                                Defer loading for this member. Must resolve to the same value on every enabled member of the toolset.

                              - `enabled: optional boolean or null`

                                Whether this member is offered to the model. Default is per member, per the toolset's documentation. A member whose enabled resolves false is withheld from the served schema.

                            - `switch_tab: optional BetaBrowserSwitchTabConfig or null`

                              `switch_tab`'s config overrides.

                              - `defer_loading: optional boolean or null`

                                Defer loading for this member. Must resolve to the same value on every enabled member of the toolset.

                              - `enabled: optional boolean or null`

                                Whether this member is offered to the model. Default is per member, per the toolset's documentation. A member whose enabled resolves false is withheld from the served schema.

                            - `triple_click: optional BetaBrowserTripleClickConfig or null`

                              `triple_click`'s config overrides.

                              - `defer_loading: optional boolean or null`

                                Defer loading for this member. Must resolve to the same value on every enabled member of the toolset.

                              - `enabled: optional boolean or null`

                                Whether this member is offered to the model. Default is per member, per the toolset's documentation. A member whose enabled resolves false is withheld from the served schema.

                            - `wait: optional BetaBrowserWaitConfig or null`

                              `wait`'s config overrides.

                              - `defer_loading: optional boolean or null`

                                Defer loading for this member. Must resolve to the same value on every enabled member of the toolset.

                              - `enabled: optional boolean or null`

                                Whether this member is offered to the model. Default is per member, per the toolset's documentation. A member whose enabled resolves false is withheld from the served schema.

                            - `zoom: optional BetaBrowserZoomConfig or null`

                              `zoom`'s config overrides.

                              - `defer_loading: optional boolean or null`

                                Defer loading for this member. Must resolve to the same value on every enabled member of the toolset.

                              - `enabled: optional boolean or null`

                                Whether this member is offered to the model. Default is per member, per the toolset's documentation. A member whose enabled resolves false is withheld from the served schema.

                        - `BetaToolComputerUse20241022 object`

                          - `type: "computer_20241022"`

                          - `display_height_px: number`

                            The height of the display in pixels.

                            minimum: 1

                          - `display_width_px: number`

                            The width of the display in pixels.

                            minimum: 1

                          - `name: "computer"`

                            Name of the tool.

                            This is how the tool will be called by the model and in `tool_use` blocks.

                          - `allowed_callers: optional array of "direct" or "code_execution_20250825" or "code_execution_20260120" or "code_execution_20260521"`

                            - `"direct"`

                            - `"code_execution_20250825"`

                            - `"code_execution_20260120"`

                            - `"code_execution_20260521"`

                          - `cache_control: optional BetaCacheControlEphemeral or null`

                            Create a cache control breakpoint at this content block.

                          - `defer_loading: optional boolean`

                            If true, tool will not be included in initial system prompt. Only loaded when returned via tool_reference from tool search.

                          - `display_number: optional number or null`

                            The X11 display number (e.g. 0, 1) for the display.

                            minimum: 0

                          - `input_examples: optional array of map[unknown]`

                          - `strict: optional boolean`

                            When true, guarantees schema validation on tool names and inputs

                        - `BetaMemoryTool20250818 object`

                          - `type: "memory_20250818"`

                          - `name: "memory"`

                            Name of the tool.

                            This is how the tool will be called by the model and in `tool_use` blocks.

                          - `allowed_callers: optional array of "direct" or "code_execution_20250825" or "code_execution_20260120" or "code_execution_20260521"`

                            - `"direct"`

                            - `"code_execution_20250825"`

                            - `"code_execution_20260120"`

                            - `"code_execution_20260521"`

                          - `cache_control: optional BetaCacheControlEphemeral or null`

                            Create a cache control breakpoint at this content block.

                          - `defer_loading: optional boolean`

                            If true, tool will not be included in initial system prompt. Only loaded when returned via tool_reference from tool search.

                          - `input_examples: optional array of map[unknown]`

                          - `strict: optional boolean`

                            When true, guarantees schema validation on tool names and inputs

                        - `BetaToolComputerUse20250124 object`

                          - `type: "computer_20250124"`

                          - `display_height_px: number`

                            The height of the display in pixels.

                            minimum: 1

                          - `display_width_px: number`

                            The width of the display in pixels.

                            minimum: 1

                          - `name: "computer"`

                            Name of the tool.

                            This is how the tool will be called by the model and in `tool_use` blocks.

                          - `allowed_callers: optional array of "direct" or "code_execution_20250825" or "code_execution_20260120" or "code_execution_20260521"`

                            - `"direct"`

                            - `"code_execution_20250825"`

                            - `"code_execution_20260120"`

                            - `"code_execution_20260521"`

                          - `cache_control: optional BetaCacheControlEphemeral or null`

                            Create a cache control breakpoint at this content block.

                          - `defer_loading: optional boolean`

                            If true, tool will not be included in initial system prompt. Only loaded when returned via tool_reference from tool search.

                          - `display_number: optional number or null`

                            The X11 display number (e.g. 0, 1) for the display.

                            minimum: 0

                          - `input_examples: optional array of map[unknown]`

                          - `strict: optional boolean`

                            When true, guarantees schema validation on tool names and inputs

                        - `BetaToolTextEditor20241022 object`

                          - `type: "text_editor_20241022"`

                          - `name: "str_replace_editor"`

                            Name of the tool.

                            This is how the tool will be called by the model and in `tool_use` blocks.

                          - `allowed_callers: optional array of "direct" or "code_execution_20250825" or "code_execution_20260120" or "code_execution_20260521"`

                            - `"direct"`

                            - `"code_execution_20250825"`

                            - `"code_execution_20260120"`

                            - `"code_execution_20260521"`

                          - `cache_control: optional BetaCacheControlEphemeral or null`

                            Create a cache control breakpoint at this content block.

                          - `defer_loading: optional boolean`

                            If true, tool will not be included in initial system prompt. Only loaded when returned via tool_reference from tool search.

                          - `input_examples: optional array of map[unknown]`

                          - `strict: optional boolean`

                            When true, guarantees schema validation on tool names and inputs

                        - `BetaToolComputerUse20251124 object`

                          - `type: "computer_20251124"`

                          - `display_height_px: number`

                            The height of the display in pixels.

                            minimum: 1

                          - `display_width_px: number`

                            The width of the display in pixels.

                            minimum: 1

                          - `name: "computer"`

                            Name of the tool.

                            This is how the tool will be called by the model and in `tool_use` blocks.

                          - `allowed_callers: optional array of "direct" or "code_execution_20250825" or "code_execution_20260120" or "code_execution_20260521"`

                            - `"direct"`

                            - `"code_execution_20250825"`

                            - `"code_execution_20260120"`

                            - `"code_execution_20260521"`

                          - `cache_control: optional BetaCacheControlEphemeral or null`

                            Create a cache control breakpoint at this content block.

                          - `defer_loading: optional boolean`

                            If true, tool will not be included in initial system prompt. Only loaded when returned via tool_reference from tool search.

                          - `display_number: optional number or null`

                            The X11 display number (e.g. 0, 1) for the display.

                            minimum: 0

                          - `enable_zoom: optional boolean`

                            Whether to enable an action to take a zoomed-in screenshot of the screen.

                          - `input_examples: optional array of map[unknown]`

                          - `strict: optional boolean`

                            When true, guarantees schema validation on tool names and inputs

                        - `BetaComputerToolset20260801 object`

                          The computer toolset: a single `tools[]` entry (carrying no
                          `name`) that declares the computer tool family. The model is
                          served the family's tool with any members disabled via `configs`
                          removed from its schema. Every member is enabled by default, zoom
                          included. The single-tool options `display_number` and
                          `enable_zoom` are not fields of a toolset entry — it carries only
                          `type`, `configs`, and `cache_control`; zoom is controlled
                          via `configs.zoom.enabled`.

                          - `type: "computer_toolset_20260801"`

                          - `cache_control: optional BetaCacheControlEphemeral or null`

                            Create a cache control breakpoint at this content block.

                          - `configs: optional BetaComputerToolsetConfigs or null`

                            Sparse per-member overrides, keyed by member name. Absent, null, and {} are equivalent; a member's defaults apply wherever its key is absent.

                            - `type: optional BetaComputerTypeConfig or null`

                              `type`'s config overrides.

                              - `defer_loading: optional boolean or null`

                                Defer loading for this member. Must resolve to the same value on every enabled member of the toolset.

                              - `enabled: optional boolean or null`

                                Whether this member is offered to the model. Default is per member, per the toolset's documentation. A member whose enabled resolves false is withheld from the served schema.

                            - `cursor_position: optional BetaComputerCursorPositionConfig or null`

                              `cursor_position`'s config overrides.

                              - `defer_loading: optional boolean or null`

                                Defer loading for this member. Must resolve to the same value on every enabled member of the toolset.

                              - `enabled: optional boolean or null`

                                Whether this member is offered to the model. Default is per member, per the toolset's documentation. A member whose enabled resolves false is withheld from the served schema.

                            - `double_click: optional BetaComputerDoubleClickConfig or null`

                              `double_click`'s config overrides.

                              - `defer_loading: optional boolean or null`

                                Defer loading for this member. Must resolve to the same value on every enabled member of the toolset.

                              - `enabled: optional boolean or null`

                                Whether this member is offered to the model. Default is per member, per the toolset's documentation. A member whose enabled resolves false is withheld from the served schema.

                            - `hold_key: optional BetaComputerHoldKeyConfig or null`

                              `hold_key`'s config overrides.

                              - `defer_loading: optional boolean or null`

                                Defer loading for this member. Must resolve to the same value on every enabled member of the toolset.

                              - `enabled: optional boolean or null`

                                Whether this member is offered to the model. Default is per member, per the toolset's documentation. A member whose enabled resolves false is withheld from the served schema.

                            - `key: optional BetaComputerKeyConfig or null`

                              `key`'s config overrides.

                              - `defer_loading: optional boolean or null`

                                Defer loading for this member. Must resolve to the same value on every enabled member of the toolset.

                              - `enabled: optional boolean or null`

                                Whether this member is offered to the model. Default is per member, per the toolset's documentation. A member whose enabled resolves false is withheld from the served schema.

                            - `left_click: optional BetaComputerLeftClickConfig or null`

                              `left_click`'s config overrides.

                              - `defer_loading: optional boolean or null`

                                Defer loading for this member. Must resolve to the same value on every enabled member of the toolset.

                              - `enabled: optional boolean or null`

                                Whether this member is offered to the model. Default is per member, per the toolset's documentation. A member whose enabled resolves false is withheld from the served schema.

                            - `left_click_drag: optional BetaComputerLeftClickDragConfig or null`

                              `left_click_drag`'s config overrides.

                              - `defer_loading: optional boolean or null`

                                Defer loading for this member. Must resolve to the same value on every enabled member of the toolset.

                              - `enabled: optional boolean or null`

                                Whether this member is offered to the model. Default is per member, per the toolset's documentation. A member whose enabled resolves false is withheld from the served schema.

                            - `left_mouse_down: optional BetaComputerLeftMouseDownConfig or null`

                              `left_mouse_down`'s config overrides.

                              - `defer_loading: optional boolean or null`

                                Defer loading for this member. Must resolve to the same value on every enabled member of the toolset.

                              - `enabled: optional boolean or null`

                                Whether this member is offered to the model. Default is per member, per the toolset's documentation. A member whose enabled resolves false is withheld from the served schema.

                            - `left_mouse_up: optional BetaComputerLeftMouseUpConfig or null`

                              `left_mouse_up`'s config overrides.

                              - `defer_loading: optional boolean or null`

                                Defer loading for this member. Must resolve to the same value on every enabled member of the toolset.

                              - `enabled: optional boolean or null`

                                Whether this member is offered to the model. Default is per member, per the toolset's documentation. A member whose enabled resolves false is withheld from the served schema.

                            - `middle_click: optional BetaComputerMiddleClickConfig or null`

                              `middle_click`'s config overrides.

                              - `defer_loading: optional boolean or null`

                                Defer loading for this member. Must resolve to the same value on every enabled member of the toolset.

                              - `enabled: optional boolean or null`

                                Whether this member is offered to the model. Default is per member, per the toolset's documentation. A member whose enabled resolves false is withheld from the served schema.

                            - `mouse_move: optional BetaComputerMouseMoveConfig or null`

                              `mouse_move`'s config overrides.

                              - `defer_loading: optional boolean or null`

                                Defer loading for this member. Must resolve to the same value on every enabled member of the toolset.

                              - `enabled: optional boolean or null`

                                Whether this member is offered to the model. Default is per member, per the toolset's documentation. A member whose enabled resolves false is withheld from the served schema.

                            - `right_click: optional BetaComputerRightClickConfig or null`

                              `right_click`'s config overrides.

                              - `defer_loading: optional boolean or null`

                                Defer loading for this member. Must resolve to the same value on every enabled member of the toolset.

                              - `enabled: optional boolean or null`

                                Whether this member is offered to the model. Default is per member, per the toolset's documentation. A member whose enabled resolves false is withheld from the served schema.

                            - `screenshot: optional BetaComputerScreenshotConfig or null`

                              `screenshot`'s config overrides.

                              - `defer_loading: optional boolean or null`

                                Defer loading for this member. Must resolve to the same value on every enabled member of the toolset.

                              - `enabled: optional boolean or null`

                                Whether this member is offered to the model. Default is per member, per the toolset's documentation. A member whose enabled resolves false is withheld from the served schema.

                            - `scroll: optional BetaComputerScrollConfig or null`

                              `scroll`'s config overrides.

                              - `defer_loading: optional boolean or null`

                                Defer loading for this member. Must resolve to the same value on every enabled member of the toolset.

                              - `enabled: optional boolean or null`

                                Whether this member is offered to the model. Default is per member, per the toolset's documentation. A member whose enabled resolves false is withheld from the served schema.

                            - `triple_click: optional BetaComputerTripleClickConfig or null`

                              `triple_click`'s config overrides.

                              - `defer_loading: optional boolean or null`

                                Defer loading for this member. Must resolve to the same value on every enabled member of the toolset.

                              - `enabled: optional boolean or null`

                                Whether this member is offered to the model. Default is per member, per the toolset's documentation. A member whose enabled resolves false is withheld from the served schema.

                            - `wait: optional BetaComputerWaitConfig or null`

                              `wait`'s config overrides.

                              - `defer_loading: optional boolean or null`

                                Defer loading for this member. Must resolve to the same value on every enabled member of the toolset.

                              - `enabled: optional boolean or null`

                                Whether this member is offered to the model. Default is per member, per the toolset's documentation. A member whose enabled resolves false is withheld from the served schema.

                            - `zoom: optional BetaComputerZoomConfig or null`

                              `zoom`'s config overrides.

                              - `defer_loading: optional boolean or null`

                                Defer loading for this member. Must resolve to the same value on every enabled member of the toolset.

                              - `enabled: optional boolean or null`

                                Whether this member is offered to the model. Default is per member, per the toolset's documentation. A member whose enabled resolves false is withheld from the served schema.

                        - `BetaToolTextEditor20250124 object`

                          - `type: "text_editor_20250124"`

                          - `name: "str_replace_editor"`

                            Name of the tool.

                            This is how the tool will be called by the model and in `tool_use` blocks.

                          - `allowed_callers: optional array of "direct" or "code_execution_20250825" or "code_execution_20260120" or "code_execution_20260521"`

                            - `"direct"`

                            - `"code_execution_20250825"`

                            - `"code_execution_20260120"`

                            - `"code_execution_20260521"`

                          - `cache_control: optional BetaCacheControlEphemeral or null`

                            Create a cache control breakpoint at this content block.

                          - `defer_loading: optional boolean`

                            If true, tool will not be included in initial system prompt. Only loaded when returned via tool_reference from tool search.

                          - `input_examples: optional array of map[unknown]`

                          - `strict: optional boolean`

                            When true, guarantees schema validation on tool names and inputs

                        - `BetaToolTextEditor20250429 object`

                          - `type: "text_editor_20250429"`

                          - `name: "str_replace_based_edit_tool"`

                            Name of the tool.

                            This is how the tool will be called by the model and in `tool_use` blocks.

                          - `allowed_callers: optional array of "direct" or "code_execution_20250825" or "code_execution_20260120" or "code_execution_20260521"`

                            - `"direct"`

                            - `"code_execution_20250825"`

                            - `"code_execution_20260120"`

                            - `"code_execution_20260521"`

                          - `cache_control: optional BetaCacheControlEphemeral or null`

                            Create a cache control breakpoint at this content block.

                          - `defer_loading: optional boolean`

                            If true, tool will not be included in initial system prompt. Only loaded when returned via tool_reference from tool search.

                          - `input_examples: optional array of map[unknown]`

                          - `strict: optional boolean`

                            When true, guarantees schema validation on tool names and inputs

                        - `BetaToolTextEditor20250728 object`

                          - `type: "text_editor_20250728"`

                          - `name: "str_replace_based_edit_tool"`

                            Name of the tool.

                            This is how the tool will be called by the model and in `tool_use` blocks.

                          - `allowed_callers: optional array of "direct" or "code_execution_20250825" or "code_execution_20260120" or "code_execution_20260521"`

                            - `"direct"`

                            - `"code_execution_20250825"`

                            - `"code_execution_20260120"`

                            - `"code_execution_20260521"`

                          - `cache_control: optional BetaCacheControlEphemeral or null`

                            Create a cache control breakpoint at this content block.

                          - `defer_loading: optional boolean`

                            If true, tool will not be included in initial system prompt. Only loaded when returned via tool_reference from tool search.

                          - `input_examples: optional array of map[unknown]`

                          - `max_characters: optional number or null`

                            Maximum number of characters to display when viewing a file. If not specified, defaults to displaying the full file.

                            minimum: 1

                          - `strict: optional boolean`

                            When true, guarantees schema validation on tool names and inputs

                        - `BetaWebSearchTool20250305 object`

                          - `type: "web_search_20250305"`

                          - `name: "web_search"`

                            Name of the tool.

                            This is how the tool will be called by the model and in `tool_use` blocks.

                          - `allowed_callers: optional array of "direct" or "code_execution_20250825" or "code_execution_20260120" or "code_execution_20260521"`

                            - `"direct"`

                            - `"code_execution_20250825"`

                            - `"code_execution_20260120"`

                            - `"code_execution_20260521"`

                          - `allowed_domains: optional array of string or null`

                            If provided, only these domains will be included in results. Cannot be used alongside `blocked_domains`.

                          - `blocked_domains: optional array of string or null`

                            If provided, these domains will never appear in results. Cannot be used alongside `allowed_domains`.

                          - `cache_control: optional BetaCacheControlEphemeral or null`

                            Create a cache control breakpoint at this content block.

                          - `defer_loading: optional boolean`

                            If true, tool will not be included in initial system prompt. Only loaded when returned via tool_reference from tool search.

                          - `max_uses: optional number or null`

                            Maximum number of times the tool can be used in the API request.

                            minimum: 1

                          - `strict: optional boolean`

                            When true, guarantees schema validation on tool names and inputs

                          - `user_location: optional BetaUserLocation or null`

                            Parameters for the user's location. Used to provide more relevant search results.

                            - `type: "approximate"`

                            - `city: optional string or null`

                              The city of the user.

                              minLength: 1, maxLength: 255

                            - `country: optional string or null`

                              The two letter [ISO country code](https://en.wikipedia.org/wiki/ISO_3166-1_alpha-2) of the user.

                              minLength: 2, maxLength: 2

                            - `region: optional string or null`

                              The region of the user.

                              minLength: 1, maxLength: 255

                            - `timezone: optional string or null`

                              The [IANA timezone](https://nodatime.org/TimeZones) of the user.

                              minLength: 1, maxLength: 255

                        - `BetaWebFetchTool20250910 object`

                          - `type: "web_fetch_20250910"`

                          - `name: "web_fetch"`

                            Name of the tool.

                            This is how the tool will be called by the model and in `tool_use` blocks.

                          - `allowed_callers: optional array of "direct" or "code_execution_20250825" or "code_execution_20260120" or "code_execution_20260521"`

                            - `"direct"`

                            - `"code_execution_20250825"`

                            - `"code_execution_20260120"`

                            - `"code_execution_20260521"`

                          - `allowed_domains: optional array of string or null`

                            List of domains to allow fetching from

                          - `blocked_domains: optional array of string or null`

                            List of domains to block fetching from

                          - `cache_control: optional BetaCacheControlEphemeral or null`

                            Create a cache control breakpoint at this content block.

                          - `citations: optional BetaCitationsConfigParam or null`

                            Citations configuration for fetched documents. Citations are disabled by default.

                          - `defer_loading: optional boolean`

                            If true, tool will not be included in initial system prompt. Only loaded when returned via tool_reference from tool search.

                          - `max_content_tokens: optional number or null`

                            Maximum number of tokens used by including web page text content in the context. The limit is approximate and does not apply to binary content such as PDFs.

                            minimum: 1

                          - `max_uses: optional number or null`

                            Maximum number of times the tool can be used in the API request.

                            minimum: 1

                          - `strict: optional boolean`

                            When true, guarantees schema validation on tool names and inputs

                          - `url_sources: optional BetaWebFetchURLSources or null`

                            Which sources contribute to the set of URLs the tool may fetch. Omitted means every source.

                            - `client_tool_results: optional BetaWebFetchURLSourceAll or BetaWebFetchURLSourceNone or BetaWebFetchURLSourceOnly or BetaWebFetchURLSourceExcept`

                              Which client tools' results contribute fetchable URLs: "all", "none", or an only or except list of client tool names from tools[].

                              - `BetaWebFetchURLSourceAll object`

                                The `url_sources` variant under which a source contributes in
                                full: every result of the tool filter's source, or all user input.

                                - `type: "all"`

                              - `BetaWebFetchURLSourceNone object`

                                The `url_sources` variant under which a source contributes nothing:
                                no result of the tool filter's source, or no user input.

                                - `type: "none"`

                              - `BetaWebFetchURLSourceOnly object`

                                The tool filter variant under which only the named tools' results
                                contribute.

                                - `type: "only"`

                                - `tools: array of BetaWebFetchURLSourceToolReference`

                                  - `type: "tool_reference"`

                                  - `name: string`

                              - `BetaWebFetchURLSourceExcept object`

                                The tool filter variant under which every result but the named
                                tools' contributes.

                                - `type: "except"`

                                - `tools: array of BetaWebFetchURLSourceToolReference`

                                  - `type: "tool_reference"`

                                  - `name: string`

                            - `server_tool_results: optional BetaWebFetchURLSourceAll or BetaWebFetchURLSourceNone or BetaWebFetchURLSourceOnly or BetaWebFetchURLSourceExcept`

                              Which server tools' results contribute fetchable URLs: "all", "none", or an only or except list of server tool names from tools[]; only web_search and web_fetch results ever contribute.

                              - `BetaWebFetchURLSourceAll object`

                                The `url_sources` variant under which a source contributes in
                                full: every result of the tool filter's source, or all user input.

                              - `BetaWebFetchURLSourceNone object`

                                The `url_sources` variant under which a source contributes nothing:
                                no result of the tool filter's source, or no user input.

                              - `BetaWebFetchURLSourceOnly object`

                                The tool filter variant under which only the named tools' results
                                contribute.

                              - `BetaWebFetchURLSourceExcept object`

                                The tool filter variant under which every result but the named
                                tools' contributes.

                            - `user_input: optional BetaWebFetchURLSourceAll or BetaWebFetchURLSourceNone`

                              Whether URLs in user messages are fetchable: "all" or "none".

                              - `BetaWebFetchURLSourceAll object`

                                The `url_sources` variant under which a source contributes in
                                full: every result of the tool filter's source, or all user input.

                              - `BetaWebFetchURLSourceNone object`

                                The `url_sources` variant under which a source contributes nothing:
                                no result of the tool filter's source, or no user input.

                        - `BetaWebSearchTool20260209 object`

                          - `type: "web_search_20260209"`

                          - `name: "web_search"`

                            Name of the tool.

                            This is how the tool will be called by the model and in `tool_use` blocks.

                          - `allowed_callers: optional array of "direct" or "code_execution_20250825" or "code_execution_20260120" or "code_execution_20260521"`

                            - `"direct"`

                            - `"code_execution_20250825"`

                            - `"code_execution_20260120"`

                            - `"code_execution_20260521"`

                          - `allowed_domains: optional array of string or null`

                            If provided, only these domains will be included in results. Cannot be used alongside `blocked_domains`.

                          - `blocked_domains: optional array of string or null`

                            If provided, these domains will never appear in results. Cannot be used alongside `allowed_domains`.

                          - `cache_control: optional BetaCacheControlEphemeral or null`

                            Create a cache control breakpoint at this content block.

                          - `defer_loading: optional boolean`

                            If true, tool will not be included in initial system prompt. Only loaded when returned via tool_reference from tool search.

                          - `max_uses: optional number or null`

                            Maximum number of times the tool can be used in the API request.

                            minimum: 1

                          - `strict: optional boolean`

                            When true, guarantees schema validation on tool names and inputs

                          - `user_location: optional BetaUserLocation or null`

                            Parameters for the user's location. Used to provide more relevant search results.

                        - `BetaWebFetchTool20260209 object`

                          - `type: "web_fetch_20260209"`

                          - `name: "web_fetch"`

                            Name of the tool.

                            This is how the tool will be called by the model and in `tool_use` blocks.

                          - `allowed_callers: optional array of "direct" or "code_execution_20250825" or "code_execution_20260120" or "code_execution_20260521"`

                            - `"direct"`

                            - `"code_execution_20250825"`

                            - `"code_execution_20260120"`

                            - `"code_execution_20260521"`

                          - `allowed_domains: optional array of string or null`

                            List of domains to allow fetching from

                          - `blocked_domains: optional array of string or null`

                            List of domains to block fetching from

                          - `cache_control: optional BetaCacheControlEphemeral or null`

                            Create a cache control breakpoint at this content block.

                          - `citations: optional BetaCitationsConfigParam or null`

                            Citations configuration for fetched documents. Citations are disabled by default.

                          - `defer_loading: optional boolean`

                            If true, tool will not be included in initial system prompt. Only loaded when returned via tool_reference from tool search.

                          - `max_content_tokens: optional number or null`

                            Maximum number of tokens used by including web page text content in the context. The limit is approximate and does not apply to binary content such as PDFs.

                            minimum: 1

                          - `max_uses: optional number or null`

                            Maximum number of times the tool can be used in the API request.

                            minimum: 1

                          - `strict: optional boolean`

                            When true, guarantees schema validation on tool names and inputs

                          - `url_sources: optional BetaWebFetchURLSources or null`

                            Which sources contribute to the set of URLs the tool may fetch. Omitted means every source.

                        - `BetaWebFetchTool20260309 object`

                          Web fetch tool with use_cache parameter for bypassing cached content.

                          - `type: "web_fetch_20260309"`

                          - `name: "web_fetch"`

                            Name of the tool.

                            This is how the tool will be called by the model and in `tool_use` blocks.

                          - `allowed_callers: optional array of "direct" or "code_execution_20250825" or "code_execution_20260120" or "code_execution_20260521"`

                            - `"direct"`

                            - `"code_execution_20250825"`

                            - `"code_execution_20260120"`

                            - `"code_execution_20260521"`

                          - `allowed_domains: optional array of string or null`

                            List of domains to allow fetching from

                          - `blocked_domains: optional array of string or null`

                            List of domains to block fetching from

                          - `cache_control: optional BetaCacheControlEphemeral or null`

                            Create a cache control breakpoint at this content block.

                          - `citations: optional BetaCitationsConfigParam or null`

                            Citations configuration for fetched documents. Citations are disabled by default.

                          - `defer_loading: optional boolean`

                            If true, tool will not be included in initial system prompt. Only loaded when returned via tool_reference from tool search.

                          - `max_content_tokens: optional number or null`

                            Maximum number of tokens used by including web page text content in the context. The limit is approximate and does not apply to binary content such as PDFs.

                            minimum: 1

                          - `max_uses: optional number or null`

                            Maximum number of times the tool can be used in the API request.

                            minimum: 1

                          - `strict: optional boolean`

                            When true, guarantees schema validation on tool names and inputs

                          - `url_sources: optional BetaWebFetchURLSources or null`

                            Which sources contribute to the set of URLs the tool may fetch. Omitted means every source.

                          - `use_cache: optional boolean`

                            Whether to use cached content. Set to false to bypass the cache and fetch fresh content. Only set to false when the user explicitly requests fresh content or when fetching rapidly-changing sources.

                        - `BetaWebSearchTool20260318 object`

                          - `type: "web_search_20260318"`

                          - `name: "web_search"`

                            Name of the tool.

                            This is how the tool will be called by the model and in `tool_use` blocks.

                          - `allowed_callers: optional array of "direct" or "code_execution_20250825" or "code_execution_20260120" or "code_execution_20260521"`

                            - `"direct"`

                            - `"code_execution_20250825"`

                            - `"code_execution_20260120"`

                            - `"code_execution_20260521"`

                          - `allowed_domains: optional array of string or null`

                            If provided, only these domains will be included in results. Cannot be used alongside `blocked_domains`.

                          - `blocked_domains: optional array of string or null`

                            If provided, these domains will never appear in results. Cannot be used alongside `allowed_domains`.

                          - `cache_control: optional BetaCacheControlEphemeral or null`

                            Create a cache control breakpoint at this content block.

                          - `defer_loading: optional boolean`

                            If true, tool will not be included in initial system prompt. Only loaded when returned via tool_reference from tool search.

                          - `max_uses: optional number or null`

                            Maximum number of times the tool can be used in the API request.

                            minimum: 1

                          - `response_inclusion: optional "full" or "excluded"`

                            How this tool's result blocks appear in the API response when the result was consumed by a completed code_execution call in the same turn. 'full' returns the complete content (default). 'excluded' drops the nested server_tool_use and result block pair entirely. Results from direct calls, or from code_execution calls that paused before completing, are always returned in full so they can be sent back on the next turn.

                            - `"full"`

                            - `"excluded"`

                          - `strict: optional boolean`

                            When true, guarantees schema validation on tool names and inputs

                          - `user_location: optional BetaUserLocation or null`

                            Parameters for the user's location. Used to provide more relevant search results.

                        - `BetaWebFetchTool20260318 object`

                          - `type: "web_fetch_20260318"`

                          - `name: "web_fetch"`

                            Name of the tool.

                            This is how the tool will be called by the model and in `tool_use` blocks.

                          - `allowed_callers: optional array of "direct" or "code_execution_20250825" or "code_execution_20260120" or "code_execution_20260521"`

                            - `"direct"`

                            - `"code_execution_20250825"`

                            - `"code_execution_20260120"`

                            - `"code_execution_20260521"`

                          - `allowed_domains: optional array of string or null`

                            List of domains to allow fetching from

                          - `blocked_domains: optional array of string or null`

                            List of domains to block fetching from

                          - `cache_control: optional BetaCacheControlEphemeral or null`

                            Create a cache control breakpoint at this content block.

                          - `citations: optional BetaCitationsConfigParam or null`

                            Citations configuration for fetched documents. Citations are disabled by default.

                          - `defer_loading: optional boolean`

                            If true, tool will not be included in initial system prompt. Only loaded when returned via tool_reference from tool search.

                          - `max_content_tokens: optional number or null`

                            Maximum number of tokens used by including web page text content in the context. The limit is approximate and does not apply to binary content such as PDFs.

                            minimum: 1

                          - `max_uses: optional number or null`

                            Maximum number of times the tool can be used in the API request.

                            minimum: 1

                          - `response_inclusion: optional "full" or "excluded"`

                            How this tool's result blocks appear in the API response when the result was consumed by a completed code_execution call in the same turn. 'full' returns the complete content (default). 'excluded' drops the nested server_tool_use and result block pair entirely. Results from direct calls, or from code_execution calls that paused before completing, are always returned in full so they can be sent back on the next turn.

                            - `"full"`

                            - `"excluded"`

                          - `strict: optional boolean`

                            When true, guarantees schema validation on tool names and inputs

                          - `url_sources: optional BetaWebFetchURLSources or null`

                            Which sources contribute to the set of URLs the tool may fetch. Omitted means every source.

                          - `use_cache: optional boolean`

                            Whether to use cached content. Set to false to bypass the cache and fetch fresh content. Only set to false when the user explicitly requests fresh content or when fetching rapidly-changing sources.

                        - `BetaAdvisorTool20260301 object`

                          - `type: "advisor_20260301"`

                          - `model: Model`

                            The model that will complete your prompt.

                            See [models](https://docs.anthropic.com/en/docs/models-overview) for additional details and options.

                            - `"claude-opus-5-6"`

                              Powerful intelligence for coding, knowledge work, and long-running agents

                            - `"claude-sonnet-5-6"`

                              Efficient model for coding and agents

                            - `"claude-fable-5-2"`

                              Built for the most ambitious work in coding, enterprise workflows, and the sciences

                            - `"claude-mythos-5-2"`

                              Built for the most demanding cybersecurity and life sciences research, available through verification programs

                            - `"claude-haiku-5-5"`

                              Fastest model for high-volume, real-time tasks

                            - `"claude-sonnet-5-5"`

                              Efficient model for coding and agents

                            - `"claude-fable-5-1"`

                              Frontier intelligence for ambitious tasks across coding, scientific discovery, and enterprise workflows

                            - `"claude-opus-5-5"`

                              Powerful intelligence for coding, knowledge work, and long-running agents

                            - `"claude-mythos-5-1"`

                              Our most capable model for cybersecurity and biology research, available through trusted access programs

                            - `"claude-sonnet-5"`

                              Efficient model for coding and agents

                            - `"claude-fable-5"`

                              Next generation of intelligence for the hardest knowledge work and coding problems

                            - `"claude-mythos-5"`

                              Most capable model for cybersecurity and biology research

                            - `"claude-opus-5"`

                              Powerful intelligence for long-running agents and coding

                            - `"claude-opus-4-8"`

                              Powerful intelligence for long-running agents and coding

                            - `"claude-opus-4-7"`

                              Powerful intelligence for long-running agents and coding

                            - `"claude-opus-4-6"`

                              Powerful intelligence for long-running agents and coding

                            - `"claude-sonnet-4-6"`

                              Best combination of speed and intelligence

                            - `"claude-haiku-4-5"`

                            - `"claude-haiku-4-5-20251001"`

                            - `"claude-opus-4-5"`

                              **Deprecated**: Will reach end-of-life on January 22, 2027. Please migrate to claude-opus-5-5. Visit https://docs.anthropic.com/en/docs/resources/model-deprecations for more information.

                              Powerful intelligence for long-running agents and coding

                            - `"claude-opus-4-5-20251101"`

                              **Deprecated**: Will reach end-of-life on January 22, 2027. Please migrate to claude-opus-5-5. Visit https://docs.anthropic.com/en/docs/resources/model-deprecations for more information.

                              Powerful intelligence for long-running agents and coding

                            - `string`

                          - `name: "advisor"`

                            Name of the tool.

                            This is how the tool will be called by the model and in `tool_use` blocks.

                          - `allowed_callers: optional array of "direct" or "code_execution_20250825" or "code_execution_20260120" or "code_execution_20260521"`

                            - `"direct"`

                            - `"code_execution_20250825"`

                            - `"code_execution_20260120"`

                            - `"code_execution_20260521"`

                          - `cache_control: optional BetaCacheControlEphemeral or null`

                            Create a cache control breakpoint at this content block.

                          - `caching: optional BetaCacheControlEphemeral or null`

                            Caching for the advisor's own prompt. When set, each advisor call writes a cache entry at the given TTL so subsequent calls in the same conversation read the stable prefix. When omitted, the advisor prompt is not cached.

                          - `defer_loading: optional boolean`

                            If true, tool will not be included in initial system prompt. Only loaded when returned via tool_reference from tool search.

                          - `max_tokens: optional number or null`

                            Bounds the advisor's total output (thinking + text) per call. When the advisor hits this cap, the returned advisor_result or advisor_redacted_result block carries stop_reason='max_tokens', and a truncation note is appended to the advice text the worker model sees (inside the encrypted blob in redacted mode). When set, the API also passes the advisor its remaining-token budget, so the advisor shapes its output toward the cap. When omitted, the advisor model's default output cap applies and the API doesn't pass a budget.

                            minimum: 1024

                          - `max_uses: optional number or null`

                            Maximum number of times the tool can be used in the API request.

                            minimum: 1

                          - `strict: optional boolean`

                            When true, guarantees schema validation on tool names and inputs

                        - `BetaToolSearchToolBM25_20251119 object`

                          - `type: "tool_search_tool_bm25_20251119" or "tool_search_tool_bm25"`

                            - `"tool_search_tool_bm25_20251119"`

                            - `"tool_search_tool_bm25"`

                          - `name: "tool_search_tool_bm25"`

                            Name of the tool.

                            This is how the tool will be called by the model and in `tool_use` blocks.

                          - `allowed_callers: optional array of "direct" or "code_execution_20250825" or "code_execution_20260120" or "code_execution_20260521"`

                            - `"direct"`

                            - `"code_execution_20250825"`

                            - `"code_execution_20260120"`

                            - `"code_execution_20260521"`

                          - `cache_control: optional BetaCacheControlEphemeral or null`

                            Create a cache control breakpoint at this content block.

                          - `defer_loading: optional boolean`

                            If true, tool will not be included in initial system prompt. Only loaded when returned via tool_reference from tool search.

                          - `strict: optional boolean`

                            When true, guarantees schema validation on tool names and inputs

                        - `BetaToolSearchToolRegex20251119 object`

                          - `type: "tool_search_tool_regex_20251119" or "tool_search_tool_regex"`

                            - `"tool_search_tool_regex_20251119"`

                            - `"tool_search_tool_regex"`

                          - `name: "tool_search_tool_regex"`

                            Name of the tool.

                            This is how the tool will be called by the model and in `tool_use` blocks.

                          - `allowed_callers: optional array of "direct" or "code_execution_20250825" or "code_execution_20260120" or "code_execution_20260521"`

                            - `"direct"`

                            - `"code_execution_20250825"`

                            - `"code_execution_20260120"`

                            - `"code_execution_20260521"`

                          - `cache_control: optional BetaCacheControlEphemeral or null`

                            Create a cache control breakpoint at this content block.

                          - `defer_loading: optional boolean`

                            If true, tool will not be included in initial system prompt. Only loaded when returned via tool_reference from tool search.

                          - `strict: optional boolean`

                            When true, guarantees schema validation on tool names and inputs

                        - `BetaMCPToolset object`

                          Configuration for a group of tools from an MCP server.

                          Allows configuring enabled status and defer_loading for all tools
                          from an MCP server, with optional per-tool overrides.

                          - `type: "mcp_toolset"`

                          - `mcp_server_name: string`

                            Name of the MCP server to configure tools for

                            minLength: 1, maxLength: 255

                          - `cache_control: optional BetaCacheControlEphemeral or null`

                            Create a cache control breakpoint at this content block.

                          - `configs: optional map[BetaMCPToolConfig] or null`

                            Configuration overrides for specific tools, keyed by tool name

                            - `defer_loading: optional boolean`

                            - `enabled: optional boolean`

                          - `default_config: optional BetaMCPToolDefaultConfig`

                            Default configuration applied to all tools from this server

                            - `defer_loading: optional boolean`

                            - `enabled: optional boolean`

                          - `tools: optional array of BetaMCPToolParam or null`

                            The server's tool listing, pinned: when present, the server is not asked for its tools before sampling and exactly these entries, with `default_config` and `configs` applied, are the toolset's tools. Copy it from the `mcp_tool_listing` block of an earlier response.

                            - `input_schema: map[unknown]`

                              The tool's input schema as the MCP server lists it, verbatim.

                            - `name: string`

                              The tool's name as the MCP server lists it (not prefixed with the server name).

                              minLength: 1

                            - `description: optional string or null`

                              The tool's description as the MCP server lists it.

                        - `BetaWaitTool20261101 object`

                          The tool that the model calls when it has nothing to do until a running
                          tool call has a result.

                          Declare it from the first request of a conversation, so that `tools` does not
                          change midway. A request must declare it once `messages` holds a `tool_result`
                          whose `status` is `running`, or a later result for the same call.

                          The API does not wait. After a `wait` call, send your next request when a
                          result is ready, or when any `timeout_seconds` in the `wait` call's input or
                          your `max_wait_seconds` has passed. In that request, answer the `wait` call
                          with a `tool_result` of its own, and send each ready result as a `tool_result`
                          with the `tool_use_id` of the call that it belongs to.

                          - `type: "wait_20261101"`

                          - `name: "wait"`

                            Name of the tool.

                            This is how the tool will be called by the model and in `tool_use` blocks.

                          - `cache_control: optional BetaCacheControlEphemeral or null`

                            Create a cache control breakpoint at this content block.

                          - `max_wait_seconds: optional number`

                            The longest that one wait may last, in seconds. The model is told this limit. The API does not enforce it, so your code must end the wait.

                            minimum: 1, maximum: 86400

                  - `cache_control: optional BetaCacheControlEphemeral or null`

                    Create a cache control breakpoint at this content block.

                - `BetaRequestToolRemovalBlock object`

                  Mid-conversation directive to withdraw a tool.

                  `tool` references a tool (or MCP toolset) by name: one declared in the
                  request's `tools` or defined earlier in `messages`. It is no longer
                  offered to the model from this point in the conversation onward.

                  - `type: "tool_removal"`

                  - `tool: BetaToolChangeToolReference or BetaToolChangeMCPToolReference or BetaToolChangeMCPToolsetReference`

                    - `BetaToolChangeToolReference object`

                      Reference to a single tool, by the name the model uses to call it: a
                      tool declared in `tools` or defined by an earlier `tool_addition`
                      block. Does not accept the composed `{server}_{name}` form the server
                      assigns to MCP-resolved tools; use `mcp_tool_reference` or
                      `mcp_toolset_reference` for those.

                    - `BetaToolChangeMCPToolReference object`

                      Reference to a single MCP tool by its server and remote name; the
                      same `server_name`/`name` pair `mcp_tool_use` carries.

                    - `BetaToolChangeMCPToolsetReference object`

                      Reference to every tool in the named MCP server's toolset.

                  - `cache_control: optional BetaCacheControlEphemeral or null`

                    Create a cache control breakpoint at this content block.

            - `BetaRequestToolAdditionBlock object`

              Mid-conversation directive to make a tool available.

              `tool` is a reference to a tool (or MCP toolset) declared in the
              request's `tools`. Under the `inline-tools-2026-09-15` beta it may
              instead be a reference to a tool defined earlier in `messages`, or a
              `tool_definition` object that carries an inline tool definition in
              `definition` (the same object a `tools` entry holds). An `mcp_toolset`
              definition also requires `mcp-client-2026-09-15` or a later MCP beta. The tool is
              offered to the model from this point in the conversation onward.

            - `BetaRequestToolRemovalBlock object`

              Mid-conversation directive to withdraw a tool.

              `tool` references a tool (or MCP toolset) by name: one declared in the
              request's `tools` or defined earlier in `messages`. It is no longer
              offered to the model from this point in the conversation onward.

            - `BetaMCPToolListingBlockParam object`

              The tool listing an MCP server returned while an earlier response was
              produced, as that response carried it. Send the assistant message back
              unchanged, this block included, and the server uses this listing for the
              matching `mcp_toolset` instead of asking the MCP server again.

              - `type: "mcp_tool_listing"`

              - `mcp_server_name: string`

                The name of the MCP server this listing came from, as `mcp_servers` declares it.

                minLength: 1, maxLength: 255

              - `tools: array of BetaMCPToolParam`

                The server's tools, exactly as the response listed them.

                - `input_schema: map[unknown]`

                  The tool's input schema as the MCP server lists it, verbatim.

                - `name: string`

                  The tool's name as the MCP server lists it (not prefixed with the server name).

                  minLength: 1

                - `description: optional string or null`

                  The tool's description as the MCP server lists it.

            - `BetaFallbackBlockParam object`

              A `fallback` block echoed back from a prior response.

              Accepted in `messages[].content` and not rendered into the prompt; not
              validated against the request's `fallbacks` chain or top-level `model`.

              When you send the assistant turn back, keep this block in its
              original position. The block marks the boundary between content produced
              before and after a fallback hop, and the server relies on that boundary
              to validate the turn: when thinking runs flank the boundary, omitting
              the block merges them into one span the server cannot validate (the
              request is rejected), and moving it into the middle of a single run is
              likewise rejected; between non-thinking blocks the block's placement has
              no effect on thinking validation.

              Some blocks from before the turn's final `fallback` block must be left
              out when you send the turn back, and no `tool_result` is sent for a
              `tool_use` block you left out.

              See the [refusals and fallback guide](https://platform.claude.com/docs/en/build-with-claude/refusals-and-fallback?sdk=http#continuing-the-conversation) to learn which blocks to keep.

              - `type: "fallback"`

              - `from: BetaFallbackInfoParam`

                Identifies one hop of a fallback transition.

                - `model: Model`

                  The model that will complete your prompt.

                  See [models](https://docs.anthropic.com/en/docs/models-overview) for additional details and options.

              - `to: BetaFallbackInfoParam`

                Identifies one hop of a fallback transition.

              - `trigger: optional unknown`

                The response block's `trigger`, echoed verbatim. Accepted and ignored by the server; any object or `null` is allowed.

        - `role: "user"`

      - `BetaAssistantMessageParam object`

        - `content: BetaMessageContentParam`

        - `role: "assistant"`

      - `BetaSystemMessageParam object`

        - `role: "system"`

        - `clear_at: optional "next_user_message" or "never" or null`

          How long this system message's text stays in front of the model. `"never"` (the default) renders it on every request that includes it. `"next_user_message"` renders it only for the user turn it follows: once a later `role: "user"` message exists in `messages` the message stays in the array (send it unchanged) but is no longer shown to the model. Only permitted on `role: "system"` messages.

          - `"next_user_message"`

          - `"never"`

        - `content: optional string or array of BetaTextBlockParam or BetaRequestToolAdditionBlock or BetaRequestToolRemovalBlock`

          - `string`

          - `Blocks = array of BetaTextBlockParam or BetaRequestToolAdditionBlock or BetaRequestToolRemovalBlock`

            - `BetaTextBlockParam object`

            - `BetaRequestToolAdditionBlock object`

              Mid-conversation directive to make a tool available.

              `tool` is a reference to a tool (or MCP toolset) declared in the
              request's `tools`. Under the `inline-tools-2026-09-15` beta it may
              instead be a reference to a tool defined earlier in `messages`, or a
              `tool_definition` object that carries an inline tool definition in
              `definition` (the same object a `tools` entry holds). An `mcp_toolset`
              definition also requires `mcp-client-2026-09-15` or a later MCP beta. The tool is
              offered to the model from this point in the conversation onward.

            - `BetaRequestToolRemovalBlock object`

              Mid-conversation directive to withdraw a tool.

              `tool` references a tool (or MCP toolset) by name: one declared in the
              request's `tools` or defined earlier in `messages`. It is no longer
              offered to the model from this point in the conversation onward.

        - `output_config: optional BetaSystemMessageOutputConfig or null`

          Per-message output configuration on a role:"system" input message.

          Fields here apply per-turn; `format` remains top-level only. An
          empty `{}` is accepted on a message that carries content; a message
          with neither content nor output_config fields is rejected.

          - `effort: optional "low" or "medium" or "high" or 2 more or null`

            How much effort the model should put into its response. Higher effort levels may result in more thorough analysis but take longer.

            Valid values are `low`, `medium`, `high`, `xhigh`, or `max`.

            - `"low"`

            - `"medium"`

            - `"high"`

            - `"xhigh"`

            - `"max"`

    - `model: Model`

      The model that will complete your prompt.

      See [models](https://docs.anthropic.com/en/docs/models-overview) for additional details and options.

    - `billing_policy: optional BetaBillingPolicy or null`

      Declares which organization is billed for this request. `{"type": "billing_policy", "bill_to": "user_profile"}` bills the customer behind the user profile named in the `anthropic-user-profile-id` header, instead of your organization. If that customer has not linked an Anthropic organization to the profile, or has not allowed your organization to bill it, the request is rejected rather than billed to you. Omit the field, or send `"bill_to": "self"` (the default), to be billed as usual.

      Message Batches does not currently support billing the customer behind a user profile. In a batch, omit the field or send `"bill_to": "self"`. A request in a batch that sets `"bill_to": "user_profile"` gets an `errored` result with an `invalid_request_error`, nobody is billed for it, and the batch's other requests run as usual.

      - `type: "billing_policy"`

      - `bill_to: optional BetaBillTo`

        Who is billed. `self`, the default, bills your organization, as if `billing_policy` were omitted. `user_profile` bills the customer behind the user profile the request names; if that customer has not linked an Anthropic organization to the profile, or has not allowed your organization to bill it, the request is rejected rather than billed to you.

        - `"self"`

        - `"user_profile"`

    - `cache_control: optional BetaCacheControlEphemeral or null`

      Top-level cache control automatically applies a cache_control marker to the last cacheable block in the request.

    - `compaction: optional BetaCompactionConfig or null`

      Compaction configuration.

      When set on `POST /v1/messages`, the request is a compaction request: the conversation in `messages` is summarized and the response holds only the resulting `compaction` block (`stop_reason` `"compaction"`), which later requests send first in `messages` in place of the messages it summarizes. `POST /v1/messages/count_tokens` accepts this parameter and ignores it: the count it returns is for the conversation in `messages` as sent. Cannot be combined with `context_management`.

      - `type: "summarize"`

      - `instructions: optional string or null`

        Replaces the server's default summarization prompt for this request. An empty or whitespace-only value counts as absent.

        maxLength: 16384

    - `container: optional BetaContainerParams or string or null`

      Container identifier for reuse across requests.

      - `BetaContainerParams object`

        Container parameters with skills to be loaded.

        - `id: optional string or null`

          Container id

        - `skills: optional array of BetaSkillParams or null`

          List of skills to load in the container

          maxItems: 20

          - `type: "anthropic" or "custom"`

            Type of skill - either 'anthropic' (built-in) or 'custom' (user-defined)

            - `"anthropic"`

            - `"custom"`

          - `skill_id: string`

            Skill ID

            minLength: 1, maxLength: 64

          - `version: optional string`

            Skill version or 'latest' for most recent version

            minLength: 1, maxLength: 64

      - `string`

    - `context_management: optional BetaContextManagementConfig or null`

      Context management configuration.

      This allows you to control how Claude manages context across multiple requests, such as whether to clear function results or not.

      - `edits: optional array of BetaClearToolUses20250919Edit or BetaClearThinking20251015Edit or BetaCompact20260112Edit`

        List of context management edits to apply

        - `BetaClearToolUses20250919Edit object`

          - `type: "clear_tool_uses_20250919"`

          - `clear_at_least: optional BetaInputTokensClearAtLeast or null`

            Minimum number of tokens that must be cleared when triggered. Context will only be modified if at least this many tokens can be removed.

            - `type: "input_tokens"`

            - `value: number`

              minimum: 0

          - `clear_tool_inputs: optional boolean or array of string or null`

            Whether to clear all tool inputs (bool) or specific tool inputs to clear (list)

            - `boolean`

            - `array of string`

          - `exclude_tools: optional array of string or null`

            Tool names whose uses are preserved from clearing

          - `keep: optional BetaToolUsesKeep`

            Number of tool uses to retain in the conversation

            - `type: "tool_uses"`

            - `value: number`

              minimum: 0

          - `trigger: optional BetaInputTokensTrigger or BetaToolUsesTrigger`

            Condition that triggers the context management strategy

            - `BetaInputTokensTrigger object`

              - `type: "input_tokens"`

              - `value: number`

                minimum: 1

            - `BetaToolUsesTrigger object`

              - `type: "tool_uses"`

              - `value: number`

                minimum: 1

        - `BetaClearThinking20251015Edit object`

          - `type: "clear_thinking_20251015"`

          - `keep: optional BetaThinkingTurns or BetaAllThinkingTurns or "all"`

            Number of most recent assistant turns to keep thinking blocks for. Older turns will have their thinking blocks removed.

            - `BetaThinkingTurns object`

              - `type: "thinking_turns"`

              - `value: number`

                minimum: 1

            - `BetaAllThinkingTurns object`

              - `type: "all"`

            - `"all"`

        - `BetaCompact20260112Edit object`

          Automatically compact older context when reaching the configured trigger threshold.

          - `type: "compact_20260112"`

          - `instructions: optional string or null`

            Additional instructions for summarization.

          - `pause_after_compaction: optional boolean`

            Whether to pause after compaction and return the compaction block to the user.

          - `trigger: optional BetaInputTokensTrigger or null`

            When to trigger compaction. Defaults to 150000 input tokens.

    - `diagnostics: optional BetaDiagnosticsParam or null`

      Request-level diagnostics. Supply `previous_message_id` to have the response include `diagnostics.cache_miss_reason` explaining any prompt-cache divergence from that prior request.

      - `previous_message_id: optional string or null`

        The `id` (`msg_...`) from this client's previous /v1/messages response. The server compares that request's prompt fingerprint against this one and returns `diagnostics.cache_miss_reason` when the prompt-cache prefix could not be reused. Pass `null` on the first turn to opt in without a prior message to compare.

        maxLength: 256

    - `fallback_credit_token: optional string or BetaFallbackCreditTokenParam or null`

      The `fallback_credit_token` from a prior refusal's `stop_details`.

      When a preceding request was refused and returned a `fallback_credit_token`,
      pass that code here on the retry to have the retry's cache-creation tokens
      for the prefix that was warm on the refused model billed at the cache-read
      rate. Must be redeemed by the same organization and workspace, with the same
      request body (optionally extended by one appended `assistant` message whose
      content is the partial text — with any trailing whitespace stripped from
      the final text block — and paired server-tool blocks streamed before the
      refusal; the appended-assistant form is not available for requests with
      `output_format` set or forced `tool_choice`), on an eligible fallback
      model, on the same platform,
      and within 5 minutes of the refusal; a mismatch is a 400. A token minted
      mid-server-tool-loop whose partial content was continuable may only be
      redeemed with the appended-assistant form — if an exact-body retry is
      rejected with a 400 saying the token must be redeemed by continuing the
      partial response, retry with the appended-assistant form instead.

      When the appended-assistant form is used on a model that otherwise disallows
      assistant-turn prefill, this token also authorizes that one prefill.

      - `string`

      - `BetaFallbackCreditTokenParam object`

        Object form of `fallback_credit_token`: the token plus a redemption
        mode.

        Requires `anthropic-beta: fallback-credit-2026-07-01`; without that
        header the field accepts the bare string only. The bare string and the
        mode-less object are equivalent (both select `strict`), so wrapping
        an existing token changes nothing by itself.

        - `token: string`

          The opaque `fallback_credit_token` from a prior refusal's `stop_details` — the same string the bare-string form carries.

          minLength: 1, maxLength: 2048

        - `mode: optional "strict" or "best_effort"`

          How a failing token affects the retry. `strict` (the default, and the bare-string behavior): a failing redemption is a 400 and the retry is not served. `best_effort`: the retry is served either way — a token-layer failure no longer rejects the request; the retry proceeds at normal price and the outcome is reported on the response's `usage.fallback_credit`. Two failures stay hard in both modes: a malformed token, and combining `fallback_credit_token` with `fallbacks`.

          - `"strict"`

          - `"best_effort"`

    - `fallbacks: optional BetaFallbacksParam or null`

      Opt-in server-side retry on one or more substitute models when the requested model declines for policy reasons. Tried in order: if the first entry also declines, the second is tried, and so on. Some models don't support fallbacks; on those models, a list of fallback models returns a 400 error. See [Server-side fallback](https://platform.claude.com/docs/en/build-with-claude/refusals-and-fallback?sdk=http#server-side-fallback). The string "default" requests the requested model's server-defined default fallback configuration. On a model that doesn't support fallbacks, the request runs on the requested model alone, so a declined request stays declined.

      - `array of BetaFallbackParam`

        - `model: Model`

          The model that will complete your prompt.

          See [models](https://docs.anthropic.com/en/docs/models-overview) for additional details and options.

        - `max_tokens: optional number or null`

          The `max_tokens` for the fallback attempt that uses this `fallbacks` entry's `model`, in place of the request's `max_tokens`. If you leave it out or set it to `null`, the attempt uses the request's `max_tokens`.

          See the [refusals and fallback guide](https://platform.claude.com/docs/en/build-with-claude/refusals-and-fallback?sdk=http#naming-your-own-fallback-models) to learn more about fallback entries.

        - `output_config: optional BetaOutputConfig or null`

          Output parameters for the fallback attempt that uses this `fallbacks` entry's `model`, combined with the request's `output_config` one field at a time.

          - `format`: If you leave it out, the attempt uses the request's `format`. If you set it to `null`, the attempt runs without a format.
          - `effort`: If you leave it out, the attempt uses the request's `effort` when `model` supports that level with the attempt's `thinking`. If the request doesn't set `effort`, if `model` doesn't support the level, or if you set `effort` to `null`, the attempt runs at the default effort of `model`.
          - `task_budget`: If you leave it out, the attempt uses the request's `task_budget` when `model` accepts a task budget of that size. If the request doesn't set `task_budget`, if `model` doesn't accept it, or if you set `task_budget` to `null`, the attempt runs without a task budget.

          Set `output_config` to `null` to run the attempt without a format or a task budget, at the default effort of `model`.

          These rules apply with the `server-side-fallback-2026-07-01` beta header.

          - `effort: optional "low" or "medium" or "high" or 2 more or null`

            How much effort the model should put into its response. Higher effort levels may result in more thorough analysis but take longer.

            Valid values are `low`, `medium`, `high`, `xhigh`, or `max`.

            - `"low"`

            - `"medium"`

            - `"high"`

            - `"xhigh"`

            - `"max"`

          - `format: optional BetaJSONOutputFormat or null`

            A schema to specify Claude's output format in responses. See [structured outputs](https://platform.claude.com/docs/en/build-with-claude/structured-outputs?sdk=http)

            - `type: "json_schema"`

            - `schema: map[unknown]`

              The JSON schema of the format

          - `task_budget: optional BetaTokenTaskBudget or null`

            Configuration for token budget tracking across contexts.

            - `type: "tokens"`

              The budget type. Currently only 'tokens' is supported.

            - `total: number`

              Total token budget across all contexts in the session.

              minimum: 1024

            - `remaining: optional number or null`

              Remaining tokens in the budget. Use this to track usage across contexts when implementing compaction client-side. Defaults to total if not provided.

              minimum: 0

        - `speed: optional "standard" or "fast" or null`

          The inference speed mode for the fallback attempt that uses this `fallbacks` entry's `model`. If you leave it out, the attempt runs at `fast` speed only when the request sets `speed` to `fast` and your organization can use fast mode on `model`.

          Otherwise, or when you set this field to `null`, the attempt runs at `standard` speed.

          These rules apply with the `server-side-fallback-2026-07-01` beta header.

          - `"standard"`

          - `"fast"`

        - `thinking: optional BetaThinkingConfigEnabled or BetaThinkingConfigDisabled or BetaThinkingConfigBetweenTools or BetaThinkingConfigAdaptive or null`

          The thinking configuration for the fallback attempt that uses this `fallbacks` entry's `model`. If you leave it out, the attempt uses the request's `thinking` when `model` supports that thinking `type`.

          If you leave it out and the request's thinking `type` is `between_tools` but `model` doesn't support `between_tools`, the attempt uses `disabled` if `model` supports it. Otherwise, if `model` doesn't support the request's thinking `type`, if the request doesn't set `thinking`, or if you set this field to `null`, the attempt uses the thinking `type` that `model` uses when a request leaves out `thinking`. The request's `thinking.display` still applies where `model` allows it.

          These rules apply with the `server-side-fallback-2026-07-01` beta header.

          - `BetaThinkingConfigEnabled object`

            - `type: "enabled"`

            - `budget_tokens: number`

              Determines how many tokens Claude can use for its internal reasoning process. Larger budgets can enable more thorough analysis for complex problems, improving response quality.

              Must be ≥1024 and less than `max_tokens`.

              See [extended thinking](https://platform.claude.com/docs/en/build-with-claude/extended-thinking?sdk=http) for details.

              minimum: 1024

            - `block_binding: optional BetaThinkingBlockBinding or null`

              Controls for block binding: what happens when a thinking block this request sends back fails the conversation check. `null`, absent or an empty object means every default.

              - `prefix_mismatch_behavior: optional BetaThinkingPrefixMismatchBehavior or null`

                "error" (default) | "drop_block". What happens when a thinking block in `messages` fails the conversation check (it was created in a different conversation, or the messages before it have changed since). "error" fails the request with a 400 error. "drop_block" removes the failing blocks and the request proceeds; each removal is reported in `input_transformations`.

                - `"error"`

                - `"drop_block"`

            - `display: optional "summarized" or "omitted" or "updates" or "titles" or null`

              Controls how thinking content appears in the response. When set to `summarized`, thinking is returned normally. When set to `omitted`, thinking content is redacted but a signature is returned for multi-turn continuity. The default depends on the model; see [Controlling thinking display](https://platform.claude.com/docs/en/build-with-claude/thinking?sdk=http#controlling-thinking-display).

              - `"summarized"`

              - `"omitted"`

              - `"updates"`

              - `"titles"`

          - `BetaThinkingConfigDisabled object`

            - `type: "disabled"`

          - `BetaThinkingConfigBetweenTools object`

            - `type: "between_tools"`

          - `BetaThinkingConfigAdaptive object`

            - `type: "adaptive"`

            - `block_binding: optional BetaThinkingBlockBinding or null`

              Controls for block binding: what happens when a thinking block this request sends back fails the conversation check. `null`, absent or an empty object means every default.

            - `display: optional "summarized" or "omitted" or "updates" or "titles" or null`

              Controls how thinking content appears in the response. When set to `summarized`, thinking is returned normally. When set to `omitted`, thinking content is redacted but a signature is returned for multi-turn continuity. The default depends on the model; see [Controlling thinking display](https://platform.claude.com/docs/en/build-with-claude/thinking?sdk=http#controlling-thinking-display).

              - `"summarized"`

              - `"omitted"`

              - `"updates"`

              - `"titles"`

      - `"default"`

    - `inference_geo: optional string or null`

      Specifies the geographic region for inference processing. If not specified, the workspace's `default_inference_geo` is used.

    - `mcp_servers: optional array of BetaRequestMCPServerURLDefinition`

      MCP servers to be utilized in this request

      maxItems: 20

      - `type: "url"`

      - `name: string`

      - `url: string`

      - `authorization_token: optional string or null`

      - `tool_configuration: optional BetaRequestMCPServerToolConfiguration or null`

        - `allowed_tools: optional array of string or null`

        - `enabled: optional boolean or null`

    - `metadata: optional BetaMetadata`

      An object describing metadata about the request.

      - `user_id: optional string or null`

        An external identifier for the user who is associated with the request.

        This should be a uuid, hash value, or other opaque identifier. Anthropic may use this id to help detect abuse. Do not include any identifying information such as name, email address, or phone number.

        maxLength: 512

    - `output_config: optional BetaOutputConfig`

      Configuration options for the model's output, such as the output format.

    - `resumption: optional BetaResumptionParam or null`

      With `{"type": "enabled"}`, a response that stops at `max_tokens`, the server timeout, `pause_turn` or a refusal leaves any incomplete block out of `content`, and `stop_details.resumption` says whether a token continues the turn. After a refusal, the token is for another model. `{"type": "disabled"}`, the default, returns no token.

      - `BetaResumptionEnabled object`

        Pause the turn at a limit.

        - `type: "enabled"`

        - `token: optional string or null`

          The token in `stop_details.resumption` of the response that this request continues.

      - `BetaResumptionDisabled object`

        End the response at a limit.

        - `type: "disabled"`

    - `server_timeout_minutes: optional number or null`

      How many minutes the server works on the request: an integer from 15 to 60. The default is 60. The value is an upper bound and is not precise. A request that is still running at the timeout ends in a `timeout_error`. With `resumption` enabled, it ends with `stop_reason: "server_timeout"` instead, unless it has no new output or the server cannot stop it cleanly. A client that enables `resumption` can set its own timeout to the same value.

      minimum: 15, maximum: 60

    - `service_tier: optional "auto" or "standard_only"`

      Determines whether to use priority capacity (if available) or standard capacity for this request.

      Anthropic offers different levels of service for your API requests. See [service-tiers](https://platform.claude.com/docs/en/api/service-tiers?sdk=http) for details.

      - `"auto"`

      - `"standard_only"`

    - `speed: optional "standard" or "fast" or null`

      The inference speed mode for this request. `"fast"` enables high output-tokens-per-second inference.

      Some models require the `fast-mode-2026-02-01` beta header when `speed` is `"fast"`. See [fast mode](https://platform.claude.com/docs/en/build-with-claude/fast-mode?sdk=http) for which models.

      - `"standard"`

      - `"fast"`

    - `stop_sequences: optional array of string`

      Custom text sequences that will cause the model to stop generating.

      Our models will normally stop when they have naturally completed their turn, which will result in a response `stop_reason` of `"end_turn"`.

      If you want the model to stop generating when it encounters custom strings of text, you can use the `stop_sequences` parameter. If the model encounters one of the custom sequences, the response `stop_reason` value will be `"stop_sequence"` and the response `stop_sequence` value will contain the matched stop sequence.

    - `stream: optional boolean`

      Whether to incrementally stream the response using server-sent events. When `true`, SDKs return a raw event stream.

      In the TypeScript, Python and Ruby SDKs, the recommended way to stream is `messages.stream()`. It sets `stream` for you and accumulates the events into the final message. See [Streaming with SDKs](https://platform.claude.com/docs/en/build-with-claude/streaming?sdk=http#streaming-with-sdks) for an example in each language.

    - `system: optional string or array of BetaTextBlockParam`

      System prompt.

      A system prompt is a way of providing context and instructions to Claude, such as specifying a particular goal or role. See our [guide to system prompts](https://platform.claude.com/docs/en/build-with-claude/prompt-engineering/claude-prompting-best-practices?sdk=http#give-claude-a-role).

      - `string`

      - `array of BetaTextBlockParam`

        - `type: "text"`

        - `text: string`

          minLength: 1

        - `cache_control: optional BetaCacheControlEphemeral or null`

          Create a cache control breakpoint at this content block.

        - `citations: optional array of BetaTextCitationParam or null`

    - `thinking: optional BetaThinkingConfigParam`

      Configuration for Claude's thinking.

      With `{"type": "adaptive"}`, Claude decides when and how much to think. With `{"type": "enabled"}` (manual extended thinking), you set a `budget_tokens` of at least 1,024. Thinking tokens count toward your `max_tokens` limit.

      Which `type` values are accepted, and what happens when you omit `thinking`, depend on the model. See [thinking](https://platform.claude.com/docs/en/build-with-claude/thinking?sdk=http#configuring-thinking) for each model's behavior.

      - `BetaThinkingConfigEnabled object`

      - `BetaThinkingConfigDisabled object`

      - `BetaThinkingConfigBetweenTools object`

      - `BetaThinkingConfigAdaptive object`

    - `thread: optional BetaMessageThreadParam or null`

      Server-held conversation state (a Thread). `{"type": "create"}` asks the server to hold this conversation's state under the response's `id`; `{"type": "continue", "previous_message_id": ...}` resumes from a previous response so only the new turn's messages are sent. The response shape is unchanged.

      - `BetaThreadCreateParams object`

        Start holding conversation state under this response's `id`.

        - `type: "create"`

      - `BetaThreadContinueParams object`

        Resume from the response named by `previous_message_id`.

        - `type: "continue"`

        - `previous_message_id: string`

          The `id` of the previous response in this Thread.

    - `tool_choice: optional BetaToolChoice`

      How the model should use the provided tools. The model can use a specific tool, any available tool, decide by itself, or not use tools at all.

      - `BetaToolChoiceAuto object`

        The model will automatically decide whether to use tools.

        - `type: "auto"`

        - `disable_parallel_tool_use: optional boolean`

          Whether to disable parallel tool use.

          Defaults to `false`. If set to `true`, the model will output at most one tool use.

      - `BetaToolChoiceAny object`

        The model will use any available tools.

        - `type: "any"`

        - `disable_parallel_tool_use: optional boolean`

          Whether to disable parallel tool use.

          Defaults to `false`. If set to `true`, the model will output exactly one tool use.

      - `BetaToolChoiceTool object`

        The model will use the specified tool with `tool_choice.name`.

        - `type: "tool"`

        - `name: string`

          The name of the tool to use.

        - `disable_parallel_tool_use: optional boolean`

          Whether to disable parallel tool use.

          Defaults to `false`. If set to `true`, the model will output exactly one tool use.

      - `BetaToolChoiceNone object`

        The model will not be allowed to use tools.

        - `type: "none"`

    - `tools: optional array of BetaToolUnion`

      Definitions of tools that the model may use.

      If you include `tools` in your API request, the model may return `tool_use` content blocks that represent the model's use of those tools. You can then run those tools using the tool input generated by the model and then optionally return results back to the model using `tool_result` content blocks.

      There are two types of tools: **client tools** and **server tools**. The behavior described below applies to client tools. For [server tools](https://platform.claude.com/docs/en/agents-and-tools/tool-use/server-tools?sdk=http), see their individual documentation as each has its own behavior (e.g., the [web search tool](https://platform.claude.com/docs/en/agents-and-tools/tool-use/web-search-tool?sdk=http)).

      Each tool definition includes:

      * `name`: Name of the tool.
      * `description`: Optional, but strongly-recommended description of the tool.
      * `input_schema`: [JSON schema](https://json-schema.org/draft/2020-12) for the tool `input` shape that the model will produce in `tool_use` output content blocks.

      For example, if you defined `tools` as:

      ```json
      [
        {
          "name": "get_stock_price",
          "description": "Get the current stock price for a given ticker symbol.",
          "input_schema": {
            "type": "object",
            "properties": {
              "ticker": {
                "type": "string",
                "description": "The stock ticker symbol, e.g. AAPL for Apple Inc."
              }
            },
            "required": ["ticker"]
          }
        }
      ]
      ```

      And then asked the model "What's the S&P 500 at today?", the model might produce `tool_use` content blocks in the response like this:

      ```json
      [
        {
          "type": "tool_use",
          "id": "toolu_01D7FLrfh4GYq7yT1ULFeyMV",
          "name": "get_stock_price",
          "input": { "ticker": "^GSPC" }
        }
      ]
      ```

      You might then run your `get_stock_price` tool with `{"ticker": "^GSPC"}` as an input, and return the following back to the model in a subsequent `user` message:

      ```json
      [
        {
          "type": "tool_result",
          "tool_use_id": "toolu_01D7FLrfh4GYq7yT1ULFeyMV",
          "content": "259.75 USD"
        }
      ]
      ```

      Tools can be used for workflows that include running client-side tools and functions, or more generally whenever you want the model to produce a particular JSON structure of output.

      See our [guide](https://platform.claude.com/docs/en/agents-and-tools/tool-use/overview?sdk=http) for more details.

      - `BetaTool object`

      - `BetaToolBash20241022 object`

      - `BetaToolBash20250124 object`

      - `BetaCodeExecutionTool20250522 object`

      - `BetaCodeExecutionTool20250825 object`

      - `BetaCodeExecutionTool20260120 object`

        A `tools` entry for the code execution tool, version `code_execution_20260120`. It adds REPL state persistence to version `code_execution_20250825`.

        REPL state persistence applies with programmatic tool calling. With it, the Python interpreter state, such as variable bindings, persists across requests that reuse the container.

        See the [code execution tool guide](https://platform.claude.com/docs/en/agents-and-tools/tool-use/code-execution-tool?sdk=http#tool-versions) to learn what each tool version adds.

      - `BetaCodeExecutionTool20260521 object`

        Code execution tool with REPL state persistence.

      - `BetaBrowserToolset20260801 object`

        The browser toolset: a single `tools[]` entry (carrying no
        `name`) that declares the browser tool family. The model is served
        the family's tool with any members disabled via `configs` removed
        from its schema.

      - `BetaToolComputerUse20241022 object`

      - `BetaMemoryTool20250818 object`

      - `BetaToolComputerUse20250124 object`

      - `BetaToolTextEditor20241022 object`

      - `BetaToolComputerUse20251124 object`

      - `BetaComputerToolset20260801 object`

        The computer toolset: a single `tools[]` entry (carrying no
        `name`) that declares the computer tool family. The model is
        served the family's tool with any members disabled via `configs`
        removed from its schema. Every member is enabled by default, zoom
        included. The single-tool options `display_number` and
        `enable_zoom` are not fields of a toolset entry — it carries only
        `type`, `configs`, and `cache_control`; zoom is controlled
        via `configs.zoom.enabled`.

      - `BetaToolTextEditor20250124 object`

      - `BetaToolTextEditor20250429 object`

      - `BetaToolTextEditor20250728 object`

      - `BetaWebSearchTool20250305 object`

      - `BetaWebFetchTool20250910 object`

      - `BetaWebSearchTool20260209 object`

      - `BetaWebFetchTool20260209 object`

      - `BetaWebFetchTool20260309 object`

        Web fetch tool with use_cache parameter for bypassing cached content.

      - `BetaWebSearchTool20260318 object`

      - `BetaWebFetchTool20260318 object`

      - `BetaAdvisorTool20260301 object`

      - `BetaToolSearchToolBM25_20251119 object`

      - `BetaToolSearchToolRegex20251119 object`

      - `BetaMCPToolset object`

        Configuration for a group of tools from an MCP server.

        Allows configuring enabled status and defer_loading for all tools
        from an MCP server, with optional per-tool overrides.

      - `BetaWaitTool20261101 object`

        The tool that the model calls when it has nothing to do until a running
        tool call has a result.

        Declare it from the first request of a conversation, so that `tools` does not
        change midway. A request must declare it once `messages` holds a `tool_result`
        whose `status` is `running`, or a later result for the same call.

        The API does not wait. After a `wait` call, send your next request when a
        result is ready, or when any `timeout_seconds` in the `wait` call's input or
        your `max_wait_seconds` has passed. In that request, answer the `wait` call
        with a `tool_result` of its own, and send each ready result as a `tool_result`
        with the `tool_use_id` of the call that it belongs to.

    - `output_format: optional BetaJSONOutputFormat or null`

      **Deprecated**: Use `output_config.format` instead. This parameter will be removed in a future release.

      A schema to specify Claude's output format in responses. `output_config.format` replaces this parameter. See [structured outputs](https://platform.claude.com/docs/en/build-with-claude/structured-outputs?sdk=http)

## Returns

- `BetaMessageBatch object`

  - `type: "message_batch"`

    Object type.

    For Message Batches, this is always `"message_batch"`.

    default: message_batch

  - `id: string`

    Unique object identifier.

    The format and length of IDs may change over time.

  - `archived_at: string or null`

    RFC 3339 datetime string representing the time at which the Message Batch was archived and its results became unavailable.

    format: date-time

  - `cancel_initiated_at: string or null`

    RFC 3339 datetime string representing the time at which cancellation was initiated for the Message Batch. Specified only if cancellation was initiated.

    format: date-time

  - `created_at: string`

    RFC 3339 datetime string representing the time at which the Message Batch was created.

    format: date-time

  - `ended_at: string or null`

    RFC 3339 datetime string representing the time at which processing for the Message Batch ended. Specified only once processing ends.

    Processing ends when every request in a Message Batch has either succeeded, errored, canceled, or expired.

    format: date-time

  - `expires_at: string`

    RFC 3339 datetime string representing the time at which the Message Batch will expire and end processing, which is 24 hours after creation.

    format: date-time

  - `processing_status: "in_progress" or "canceling" or "ended"`

    Processing status of the Message Batch.

    - `"in_progress"`

    - `"canceling"`

    - `"ended"`

  - `request_counts: BetaMessageBatchRequestCounts`

    Tallies requests within the Message Batch, categorized by their status.

    Requests start as `processing` and move to one of the other statuses only once processing of the entire batch ends. The sum of all values always matches the total number of requests in the batch.

    - `canceled: number`

      Number of requests in the Message Batch that have been canceled.

      This is zero until processing of the entire Message Batch has ended.

      default: 0

    - `errored: number`

      Number of requests in the Message Batch that encountered an error.

      This is zero until processing of the entire Message Batch has ended.

      default: 0

    - `expired: number`

      Number of requests in the Message Batch that have expired.

      This is zero until processing of the entire Message Batch has ended.

      default: 0

    - `processing: number`

      Number of requests in the Message Batch that are processing.

      default: 0

    - `succeeded: number`

      Number of requests in the Message Batch that have completed successfully.

      This is zero until processing of the entire Message Batch has ended.

      default: 0

  - `results_url: string or null`

    URL to a `.jsonl` file containing the results of the Message Batch requests. Specified only once processing ends.

    Results in the file are not guaranteed to be in the same order as requests. Use the `custom_id` field to match results to requests.

## Errors

Any method can also return the general [HTTP errors](https://platform.claude.com/docs/en/api/errors?sdk=http).

Each code below is the value of `error.details.error_code` in the response body.

- `claude_code_key_creator_not_member` (HTTP status 400)

  The API key belongs to the Claude Code workspace, and the user who created it is no longer a member of the organization or of that workspace.

- `cmek_key_disabled` (HTTP status 400)

  The workspace's customer-managed encryption key is disabled or revoked. Re-enable the key, then retry.

- `organization_on_hold` (HTTP status 400)

  Anthropic has disabled the organization for trust and safety reasons. An organization disabled for any other reason, such as billing, does not get this code. `appeal_url`, when present, is where the organization can appeal.

- `workspace_human_review_disabled` (HTTP status 400)

  The request's Workspace has Human Review turned off, and this operation is not available there. Use a Workspace with Human Review on.

- `linked_billing_required` (HTTP status 403)

  The organization can only send requests that are billed to a customer through Linked billing. This request doesn't bill a user profile, or it bills one that's linked to the organization itself. Set `billing_policy.bill_to` to `"user_profile"` and name the customer's user profile in the `anthropic-user-profile-id` header.

- `enforced_spend_limit_reached` (HTTP status 429)

  The organization has crossed the monthly API usage threshold of its API tier.

## Example

```bash
curl https://api.anthropic.com/v1/messages/batches \
    -H 'Content-Type: application/json' \
    -H 'anthropic-version: 2026-10-21' \
    -H "Authorization: Bearer $ANTHROPIC_API_KEY" \
    -d '{
          "requests": [
            {
              "custom_id": "my-custom-id-1",
              "params": {
                "max_tokens": 1024,
                "messages": [
                  {
                    "content": "Hello, world",
                    "role": "user"
                  }
                ],
                "model": "claude-opus-5-5"
              }
            }
          ]
        }'
```

### Response (200)

```json
{
  "id": "msgbatch_013Zva2CMHLNnXjNJJKqJ2EF",
  "archived_at": "2024-08-20T18:37:24.100435Z",
  "cancel_initiated_at": "2024-08-20T18:37:24.100435Z",
  "created_at": "2024-08-20T18:37:24.100435Z",
  "ended_at": "2024-08-20T18:37:24.100435Z",
  "expires_at": "2024-08-20T18:37:24.100435Z",
  "processing_status": "in_progress",
  "request_counts": {
    "canceled": 10,
    "errored": 30,
    "expired": 10,
    "processing": 100,
    "succeeded": 50
  },
  "results_url": "https://api.anthropic.com/v1/messages/batches/msgbatch_013Zva2CMHLNnXjNJJKqJ2EF/results",
  "type": "message_batch"
}
```

## Example (Claude Platform on AWS)

```bash
curl https://aws-external-anthropic.$AWS_REGION.api.aws/v1/messages/batches \
    -H 'Content-Type: application/json' \
    -H 'anthropic-version: 2026-10-21' \
    --aws-sigv4 "aws:amz:$AWS_REGION:aws-external-anthropic" \
    --user "$AWS_ACCESS_KEY_ID:$AWS_SECRET_ACCESS_KEY" \
    -H "x-amz-security-token: $AWS_SESSION_TOKEN" \
    -H "anthropic-workspace-id: $ANTHROPIC_AWS_WORKSPACE_ID" \
    -d '{
          "requests": [
            {
              "custom_id": "my-custom-id-1",
              "params": {
                "max_tokens": 1024,
                "messages": [
                  {
                    "content": "Hello, world",
                    "role": "user"
                  }
                ],
                "model": "claude-opus-5-5"
              }
            }
          ]
        }'
```

## Example (Google Cloud, Anthropic managed)

```bash
curl https://claude.googleapis.com/v1/projects/$ANTHROPIC_GOOGLE_CLOUD_PROJECT/locations/global/workspaces/$ANTHROPIC_GOOGLE_CLOUD_WORKSPACE_ID/invoke/v1/messages/batches \
    -H 'Content-Type: application/json' \
    -H 'anthropic-version: 2026-10-21' \
    -H "Authorization: Bearer $(gcloud auth application-default print-access-token)" \
    -d '{
          "requests": [
            {
              "custom_id": "my-custom-id-1",
              "params": {
                "max_tokens": 1024,
                "messages": [
                  {
                    "content": "Hello, world",
                    "role": "user"
                  }
                ],
                "model": "claude-opus-5-5"
              }
            }
          ]
        }'
```