---
title: Create a Telemetry Destination
url: https://platform.claude.com/docs/en/api/beta/organization/telemetry_destinations/create
---

# Create a Telemetry Destination

**POST** `/v1/organizations/telemetry_destinations`

Register an OpenTelemetry destination for the organization.

The destination starts in state `enabled`. An organization can have at most 10 destinations, including disabled ones.

See the [OpenTelemetry export guide](https://platform.claude.com/docs/en/manage-claude/opentelemetry/api?sdk=http#add-a-destination) to learn more about adding a destination.

## Headers

- `"anthropic-version": optional string`

  The version of the Claude API you want to use.

  Read more about versioning and our version history [here](https://platform.claude.com/docs/en/api/versioning?sdk=http).

- `"anthropic-beta": optional array of AnthropicBeta`

  Optional header to specify the beta version(s) you want to use.

  - `string`

  - `"computer-use-2024-10-22"`

  - `"computer-use-2025-01-24"`

  - `"output-128k-2025-02-19"`

  - `"mcp-client-2025-04-04"`

  - `"mcp-client-2025-11-20"`

  - `"dev-full-thinking-2025-05-14"`

  - `"interleaved-thinking-2025-05-14"`

  - `"code-execution-2025-05-22"`

  - `"context-1m-2025-08-07"`

  - `"context-management-2025-06-27"`

  - `"model-context-window-exceeded-2025-08-26"`

  - `"fast-mode-2026-02-01"`

  - `"output-300k-2026-03-24"`

  - `"user-profiles-2026-03-24"`

  - `"user-profiles-2026-08-18"`

  - `"user-profiles-2026-09-04"`

  - `"advisor-tool-2026-03-01"`

  - `"managed-agents-2026-04-01"`

  - `"dreaming-2026-04-21"`

  - `"thinking-token-count-2026-05-13"`

  - `"server-side-fallback-2026-06-01"`

  - `"server-side-fallback-2026-07-01"`

  - `"fallback-credit-2026-06-01"`

  - `"fallback-credit-2026-07-01"`

  - `"agent-memory-2026-07-22"`

  - `"mid-conversation-tool-changes-2026-07-01"`

  - `"compact-2026-01-12"`

  - `"computer-use-2025-11-24"`

  - `"mcp-tunnels-2026-06-22"`

  - `"structured-outputs-2025-11-13"`

  - `"task-budgets-2026-03-13"`

  - `"thinking-display-updates-2026-08-18"`

  - `"mid-conversation-output-config-2026-07-01"`

  - `"thinking-binding-controls-2026-08-01"`

  - `"mid-conversation-system-clear-at-2026-08-21"`

  - `"compact-2026-09-04"`

  - `"inline-tools-2026-09-15"`

  - `"mcp-client-2026-09-15"`

  - `"ce-plugins-2026-09-01"`

  - `"spend-limit-reads-2026-09-26"`

  - `"telemetry-destinations-2026-08-11"`

  - `"webhooks-2026-10-07"`

  - `"admin-user-sign-out-2026-10-08"`

  - `"message-threads-2026-08-12"`

  - `"analytics-usage-cost-2026-08-24"`

  - `"experimental-claude-tag-2026-10-21"`

  - `"admin-ip-allowlist-2026-10-22"`

  - `"ce-claude-code-managed-settings-2026-10-06"`

  - `"ce-connectors-2026-09-16"`

  - `"ce-project-tags-2026-10-09"`

  - `"efs-2026-10-01"`

  - `"google-managed-data-controls-2026-09-01"`

  - `"mcp-client-2026-11-21"`

  - `"platform-efs-attestation-2026-11-05"`

  - `"resumption-2026-10-08"`

  - `"thinking-display-titles-2026-12-01"`

  - `"user-profiles-billing-2026-10-01"`

## Body parameters

- `endpoint_url: string`

  The base URL of your collector's OTLP/HTTP endpoint, for example `https://gateway.example.com`.

  The URL must use `https` and a hostname, not an IP address. The port, if given, must be 443. The URL must not contain a query string, a fragment, or a username and password. At most 2,048 characters.

  A path prefix, such as `/otlp`, is allowed. Don't include the per-signal path (`/v1/traces`), because the API appends it on delivery. If your collector takes traces on another path, also set `traces.endpoint_url`.

  minLength: 1, maxLength: 2048

- `workspaces: BetaTelemetryDestinationWorkspacesParams`

  Which of the organization's workspaces the destination covers.

  - `BetaTelemetryDestinationWorkspacesAllParams object`

    Cover every workspace of the organization. Doesn't take `workspace_ids`.

    An update that sets `all` empties the destination's workspace list.

    - `type: "all"`

  - `BetaTelemetryDestinationWorkspacesIncludeParams object`

    Cover only the workspaces on the list.

    - `type: "include"`

    - `workspace_ids: optional array of string`

      The IDs of the workspaces on the destination's list (`wrkspc_...`). At most 100 per request.

      On create, these workspaces become the destination's list. If you leave `workspace_ids` out, the list starts empty. If the API refuses one of the IDs, it doesn't create the destination.

      On update, `workspace_ids` replaces the whole list. A workspace that stays on the list keeps its entry and its `created_at`. An empty array empties the list. If you leave `workspace_ids` out and the type stays the same, the list doesn't change. If you leave it out and the type changes, the new list starts empty. After a change to `include` without `workspace_ids`, the destination doesn't cover any workspace until one is added. After a change to `exclude` without `workspace_ids`, it covers every workspace.

      An ID sent more than once is added once. An archived workspace can't be added to a list. An update can keep an archived workspace that is already on the list.

  - `BetaTelemetryDestinationWorkspacesExcludeParams object`

    Cover every workspace of the organization except the workspaces on the list.

    - `type: "exclude"`

    - `workspace_ids: optional array of string`

      The IDs of the workspaces on the destination's list (`wrkspc_...`). At most 100 per request.

      On create, these workspaces become the destination's list. If you leave `workspace_ids` out, the list starts empty. If the API refuses one of the IDs, it doesn't create the destination.

      On update, `workspace_ids` replaces the whole list. A workspace that stays on the list keeps its entry and its `created_at`. An empty array empties the list. If you leave `workspace_ids` out and the type stays the same, the list doesn't change. If you leave it out and the type changes, the new list starts empty. After a change to `include` without `workspace_ids`, the destination doesn't cover any workspace until one is added. After a change to `exclude` without `workspace_ids`, it covers every workspace.

      An ID sent more than once is added once. An archived workspace can't be added to a list. An update can keep an archived workspace that is already on the list.

- `display_name: optional string or null`

  Human-readable name for the destination. Optional. 1 to 255 characters.

- `headers: optional map[string]`

  Request headers that the API sends with every delivery, typically your collector's authentication header (for example `authorization`).

  The API never returns the values. Reads show only `header_names`.

  At most 20 headers. Names are at most 128 characters. Two names can't differ only in case. Values are printable ASCII, at most 4,096 characters, and can't begin or end with a space. Names and values together are at most 16,384 bytes.

  Reserved names are rejected, for example `host`, `cookie`, `user-agent`, and names that start with `content-`, `proxy-`, `x-forwarded-`, or `anthropic-`. For this check, `_` in a name counts as `-`.

- `traces: optional BetaTelemetryDestinationTracesParams or null`

  The settings for the traces that the destination receives. If you leave it out, every setting takes its default.

  - `content_mode: optional BetaTelemetryDestinationContentMode or null`

    What the exported spans contain. Defaults to `metadata_only` on create.

    On update, `null` sets `metadata_only`.

    - `"metadata_only"`

      The spans contain identifiers, timing, status, token counts, and similar metadata. They don't contain prompt text, completion text, or tool inputs and outputs.

    - `"content"`

      The spans contain the same metadata as `metadata_only`, plus message and tool content.

      An organization with a data-handling restriction, such as under HIPAA, can't choose this mode. The API exports only metadata for such an organization, even to a destination that already has `content`.

  - `enabled: optional boolean`

    Whether the destination receives traces. Defaults to true on create. It cannot be null.

  - `endpoint_url: optional string or null`

    The full URL of your collector's traces endpoint, for a collector that takes traces on a path other than `/v1/traces`. The API posts traces to it exactly as given and appends nothing.

    The same rules as for the destination's `endpoint_url` apply, except that any path is allowed. It must have the same scheme, host, and port as the destination's `endpoint_url`. At most 2,048 characters.

    On create, `null` is the same as leaving it out. On update, `null` removes it. The API then posts traces to the destination's `endpoint_url` with `/v1/traces` appended. A change of this URL alone keeps the registered headers.

    maxLength: 2048

  - `max_content_bytes: optional number or null`

    The most bytes of content that one exported span can contain, from 1 up to the API's maximum. `null` sets no bound, so only the API's maximum applies.

    On create, leaving it out is the same as `null`. The error for a value above the maximum states the maximum.

    format: int32

## Returns

- `BetaTelemetryDestination object`

  An OpenTelemetry destination: an OTLP/HTTP endpoint, the request headers sent with every delivery to it, what the exported spans contain, and which workspaces it covers. A destination belongs to an organization. A workspace's spans go to every enabled destination that covers it.

  - `type: "telemetry_destination"`

  - `id: string`

    The unique ID of the destination (`tdst_...`).

  - `created_at: string`

    Time the destination was created.

    format: date-time

  - `delivery_health: BetaTelemetryDestinationDeliveryHealth`

    The most recent delivery results for this destination.

    - `traces: BetaTelemetryDestinationSignalDeliveryHealth`

      The most recent results of the deliveries of spans to this destination.

      - `last_error: string or null`

        A message that describes the most recent failed delivery to the destination, or `null` if no delivery has failed yet.

        Examples are `temporary DNS failure`, `TLS failure`, `timeout`, `connection failure`, `invalid address`, `HTTP error (status 503)`, and `redirect (status 301)`. The message is `invalid address` both for a hostname that doesn't exist and for an address that isn't publicly routable. It never contains the endpoint's response body, a header value, a network address, or TLS details.

        `last_error` and `last_error_at` always change together. A later successful delivery doesn't clear them. If `last_success_at` is later than `last_error_at`, a delivery has succeeded since this failure.

        See the [OpenTelemetry export guide](https://platform.claude.com/docs/en/manage-claude/opentelemetry/api?sdk=http#delivery-errors) to learn the likely cause of each error.

      - `last_error_at: string or null`

        Time of the failure that `last_error` describes. Changes together with `last_error`. Null until a delivery first fails.

        format: date-time

      - `last_success_at: string or null`

        Time of the most recent successful delivery to the destination, or `null` if no delivery has succeeded yet.

        format: date-time

  - `display_name: string or null`

    Human-readable name for the destination. Null when none was set.

  - `endpoint_url: string`

    The base URL of the destination's OTLP/HTTP endpoint, exactly as registered.

    The API appends the per-signal path, such as `/v1/traces`, on delivery, unless `traces.endpoint_url` is set.

  - `header_names: array of string`

    Names of the registered request headers. Header values are write-only and are never returned.

  - `state: BetaTelemetryDestinationState`

    Whether the destination receives deliveries.

    - `BetaTelemetryDestinationStateEnabled object`

      The telemetry destination receives the spans of the workspaces that it covers.

      - `type: "enabled"`

    - `BetaTelemetryDestinationStateDisabled object`

      The API doesn't deliver anything to the telemetry destination.

      Spans produced while it is disabled aren't delivered later.

      - `type: "disabled"`

      - `reason: BetaTelemetryDestinationDisabledReason`

        Whether a caller or the API disabled the destination and, when the API did, why. Read-only.

        - `BetaTelemetryDestinationDisabledReasonCaller object`

          A caller disabled the destination with an update that set `state` to `disabled`.

          - `type: "caller"`

        - `BetaTelemetryDestinationDisabledReasonSustainedFailure object`

          The API disabled the destination because deliveries to it failed, with no successful delivery in between, for longer than a threshold that Anthropic configures and that is not part of this contract. The reason is `invalid_address` instead when the most recent failed delivery failed with an invalid address.

          - `type: "sustained_failure"`

        - `BetaTelemetryDestinationDisabledReasonInvalidAddress object`

          The API disabled the destination because deliveries to it failed for longer than the same threshold as for `sustained_failure`, and the most recent failed delivery failed with an invalid address: the DNS answer says that the endpoint's hostname doesn't exist or doesn't have an address, or the address that the API would connect to isn't publicly routable or is reserved, for example a loopback, link-local, private-network, or cloud-metadata address. The API doesn't connect to such an address, and retries the delivery a bounded number of times as it does after a timeout. A timeout or a server failure of the DNS lookup is a temporary DNS failure instead, not an invalid address.

          - `type: "invalid_address"`

        - `BetaTelemetryDestinationDisabledReasonRedirect object`

          The API disabled the destination because the endpoint answered a delivery with a 3xx status. Redirects are never followed, and one such answer disables the destination at once.

          - `type: "redirect"`

  - `traces: BetaTelemetryDestinationTraces`

    The destination's settings for the traces it receives.

    - `content_mode: BetaTelemetryDestinationContentMode`

      What the exported spans contain.

      - `"metadata_only"`

        The spans contain identifiers, timing, status, token counts, and similar metadata. They don't contain prompt text, completion text, or tool inputs and outputs.

      - `"content"`

        The spans contain the same metadata as `metadata_only`, plus message and tool content.

        An organization with a data-handling restriction, such as under HIPAA, can't choose this mode. The API exports only metadata for such an organization, even to a destination that already has `content`.

    - `enabled: boolean`

      Whether the destination receives traces. A destination whose `enabled` is false keeps its other settings.

    - `endpoint_url: string or null`

      The full URL that the API posts traces to, exactly as registered, or `null` if the destination doesn't have one.

      When it is `null`, the API posts traces to the destination's `endpoint_url` with `/v1/traces` appended.

    - `max_content_bytes: number or null`

      The most bytes of content that one exported span can contain, or `null` if only the API's maximum applies.

      Content means model prompts and responses, and tool inputs and outputs. The API shortens longer content to this size before it delivers the span. A destination whose `content_mode` is `metadata_only` keeps this value. It applies once `content_mode` is `content`.

      format: int32

  - `updated_at: string`

    Time of the last change to the destination's configuration or state. Changes to `delivery_health` don't change it.

    An update that sets a header value always changes it, even when the value is the same as before. Adding or removing a single workspace on the destination's list doesn't change it. An update that changes the list does.

    format: date-time

  - `workspaces: BetaTelemetryDestinationWorkspaces`

    Which of the organization's workspaces the destination covers.

    - `BetaTelemetryDestinationWorkspacesAll object`

      The destination covers every workspace of the organization, including the default workspace, archived workspaces, and workspaces created later. It doesn't have a list.

      - `type: "all"`

    - `BetaTelemetryDestinationWorkspacesInclude object`

      The destination covers the workspaces on its list, and no others.

      - `type: "include"`

    - `BetaTelemetryDestinationWorkspacesExclude object`

      The destination covers every workspace of the organization except the workspaces on its list. A workspace created later is covered until it is added to the list.

      - `type: "exclude"`

## Example

```bash
curl https://api.anthropic.com/v1/organizations/telemetry_destinations \
    -H 'Content-Type: application/json' \
    -H 'anthropic-version: 2026-10-21' \
    -H "Authorization: Bearer $ANTHROPIC_API_KEY" \
    -d '{
          "endpoint_url": "https://gateway.example.com",
          "workspaces": {
            "type": "all"
          }
        }'
```

### Response (200)

```json
{
  "id": "id",
  "created_at": "2019-12-27T18:11:19.117Z",
  "delivery_health": {
    "traces": {
      "last_error": "last_error",
      "last_error_at": "2019-12-27T18:11:19.117Z",
      "last_success_at": "2019-12-27T18:11:19.117Z"
    }
  },
  "display_name": "display_name",
  "endpoint_url": "endpoint_url",
  "header_names": [
    "string"
  ],
  "state": {
    "type": "enabled"
  },
  "traces": {
    "content_mode": "metadata_only",
    "enabled": true,
    "endpoint_url": "endpoint_url",
    "max_content_bytes": 0
  },
  "type": "telemetry_destination",
  "updated_at": "2019-12-27T18:11:19.117Z",
  "workspaces": {
    "type": "all"
  }
}
```

## Example (Claude Platform on AWS)

```bash
curl https://aws-external-anthropic.$AWS_REGION.api.aws/v1/organizations/telemetry_destinations \
    -H 'Content-Type: application/json' \
    -H 'anthropic-version: 2026-10-21' \
    --aws-sigv4 "aws:amz:$AWS_REGION:aws-external-anthropic" \
    --user "$AWS_ACCESS_KEY_ID:$AWS_SECRET_ACCESS_KEY" \
    -H "x-amz-security-token: $AWS_SESSION_TOKEN" \
    -H "anthropic-workspace-id: $ANTHROPIC_AWS_WORKSPACE_ID" \
    -d '{
          "endpoint_url": "https://gateway.example.com",
          "workspaces": {
            "type": "all"
          }
        }'
```

## Example (Google Cloud, Anthropic managed)

```bash
curl https://claude.googleapis.com/v1/projects/$ANTHROPIC_GOOGLE_CLOUD_PROJECT/locations/global/claudeOrganization/invoke/v1/organizations/telemetry_destinations \
    -H 'Content-Type: application/json' \
    -H 'anthropic-version: 2026-10-21' \
    -H "Authorization: Bearer $(gcloud auth application-default print-access-token)" \
    -d '{
          "endpoint_url": "https://gateway.example.com",
          "workspaces": {
            "type": "all"
          }
        }'
```