---
title: Create a Vault
url: https://platform.claude.com/docs/en/api/beta/vaults/create
---

# Create a Vault

**POST** `/v1/vaults`

Create a Vault

## Headers

- `"anthropic-version": optional string`

  The version of the Claude API you want to use.

  Read more about versioning and our version history [here](https://platform.claude.com/docs/en/api/versioning?sdk=http).

- `"anthropic-beta": optional array of AnthropicBeta`

  This endpoint is in beta: requests must send `managed-agents-2026-04-01` in this header.

  - `string`

  - `"computer-use-2024-10-22"`

  - `"computer-use-2025-01-24"`

  - `"output-128k-2025-02-19"`

  - `"mcp-client-2025-04-04"`

  - `"mcp-client-2025-11-20"`

  - `"dev-full-thinking-2025-05-14"`

  - `"interleaved-thinking-2025-05-14"`

  - `"code-execution-2025-05-22"`

  - `"context-1m-2025-08-07"`

  - `"context-management-2025-06-27"`

  - `"model-context-window-exceeded-2025-08-26"`

  - `"fast-mode-2026-02-01"`

  - `"output-300k-2026-03-24"`

  - `"user-profiles-2026-03-24"`

  - `"user-profiles-2026-08-18"`

  - `"user-profiles-2026-09-04"`

  - `"advisor-tool-2026-03-01"`

  - `"managed-agents-2026-04-01"`

  - `"dreaming-2026-04-21"`

  - `"thinking-token-count-2026-05-13"`

  - `"server-side-fallback-2026-06-01"`

  - `"server-side-fallback-2026-07-01"`

  - `"fallback-credit-2026-06-01"`

  - `"fallback-credit-2026-07-01"`

  - `"agent-memory-2026-07-22"`

  - `"mid-conversation-tool-changes-2026-07-01"`

  - `"compact-2026-01-12"`

  - `"computer-use-2025-11-24"`

  - `"mcp-tunnels-2026-06-22"`

  - `"structured-outputs-2025-11-13"`

  - `"task-budgets-2026-03-13"`

  - `"thinking-display-updates-2026-08-18"`

  - `"mid-conversation-output-config-2026-07-01"`

  - `"thinking-binding-controls-2026-08-01"`

  - `"mid-conversation-system-clear-at-2026-08-21"`

  - `"compact-2026-09-04"`

  - `"inline-tools-2026-09-15"`

  - `"mcp-client-2026-09-15"`

  - `"ce-plugins-2026-09-01"`

  - `"spend-limit-reads-2026-09-26"`

  - `"telemetry-destinations-2026-08-11"`

  - `"webhooks-2026-10-07"`

  - `"admin-user-sign-out-2026-10-08"`

  - `"message-threads-2026-08-12"`

  - `"analytics-usage-cost-2026-08-24"`

  - `"experimental-claude-tag-2026-10-21"`

  - `"admin-ip-allowlist-2026-10-22"`

  - `"ce-claude-code-managed-settings-2026-10-06"`

  - `"ce-connectors-2026-09-16"`

  - `"ce-project-tags-2026-10-09"`

  - `"efs-2026-10-01"`

  - `"google-managed-data-controls-2026-09-01"`

  - `"mcp-client-2026-11-21"`

  - `"platform-efs-attestation-2026-11-05"`

  - `"resumption-2026-10-08"`

  - `"thinking-display-titles-2026-12-01"`

  - `"user-profiles-billing-2026-10-01"`

- `"anthropic-workspace-id": optional string`

  Optional header to select the Workspace for this request. The value is a Workspace ID (for example, `wrkspc_011CZkZaBF1tNoB5wlCeusgy`).

  Only needed for credentials that can act on more than one Workspace. A credential that belongs to a specific Workspace may omit it; if sent, it must match that Workspace.

## Body parameters

- `display_name: string`

  Human-readable name for the vault. 1-255 characters.

  minLength: 1, maxLength: 255

- `metadata: optional map[string]`

  Arbitrary key-value metadata to attach to the vault. Maximum 16 pairs, keys up to 64 chars, values up to 512 chars.

## Returns

- `BetaManagedAgentsVault object`

  A vault that stores credentials for use by agents during sessions.

  - `type: "vault"`

  - `id: string`

    The unique ID of the vault (`vlt_...`).

  - `archived_at: string or null`

    When the vault was archived. Null if not archived.

    format: date-time

  - `created_at: string`

    A timestamp in RFC 3339 format

    format: date-time

  - `display_name: string`

    Human-readable name for the vault.

  - `metadata: map[string]`

    Arbitrary key-value metadata attached to the vault.

  - `updated_at: string`

    A timestamp in RFC 3339 format

    format: date-time

## Example

```bash
curl https://api.anthropic.com/v1/vaults \
    -H 'Content-Type: application/json' \
    -H 'anthropic-version: 2026-10-21' \
    -H 'anthropic-beta: managed-agents-2026-04-01' \
    -H "Authorization: Bearer $ANTHROPIC_API_KEY" \
    -d '{
          "display_name": "Example vault",
          "metadata": {
            "environment": "production"
          }
        }'
```

### Response (200)

```json
{
  "id": "vlt_011CZkZDLs7fYzm1hXNPeRjv",
  "archived_at": null,
  "created_at": "2026-03-15T10:00:00Z",
  "display_name": "Example vault",
  "metadata": {
    "environment": "production"
  },
  "type": "vault",
  "updated_at": "2026-03-15T10:00:00Z"
}
```

## Example (Claude Platform on AWS)

```bash
curl https://aws-external-anthropic.$AWS_REGION.api.aws/v1/vaults \
    -H 'Content-Type: application/json' \
    -H 'anthropic-version: 2026-10-21' \
    -H 'anthropic-beta: managed-agents-2026-04-01' \
    --aws-sigv4 "aws:amz:$AWS_REGION:aws-external-anthropic" \
    --user "$AWS_ACCESS_KEY_ID:$AWS_SECRET_ACCESS_KEY" \
    -H "x-amz-security-token: $AWS_SESSION_TOKEN" \
    -H "anthropic-workspace-id: $ANTHROPIC_AWS_WORKSPACE_ID" \
    -d '{
          "display_name": "Example vault",
          "metadata": {
            "environment": "production"
          }
        }'
```

## Example (Google Cloud, Anthropic managed)

```bash
curl https://claude.googleapis.com/v1/projects/$ANTHROPIC_GOOGLE_CLOUD_PROJECT/locations/global/workspaces/$ANTHROPIC_GOOGLE_CLOUD_WORKSPACE_ID/invoke/v1/vaults \
    -H 'Content-Type: application/json' \
    -H 'anthropic-version: 2026-10-21' \
    -H 'anthropic-beta: managed-agents-2026-04-01' \
    -H "Authorization: Bearer $(gcloud auth application-default print-access-token)" \
    -d '{
          "display_name": "Example vault",
          "metadata": {
            "environment": "production"
          }
        }'
```