---
title: Create Action URL
url: https://platform.claude.com/docs/en/api/beta/user_profiles/action_urls/create
---

# Create Action URL

**POST** `/v1/user_profiles/{user_profile_id}/action_urls`

Create a link that sends the profile's end customer to the Verification Portal.

See [Send an end customer a link to the Verification Portal](https://platform.claude.com/docs/en/manage-claude/user-profiles-verification-portal?sdk=http) for when to create the link and what the end customer sees.

## Path parameters

- `user_profile_id: string`

  The ID of the user profile the action is for (`uprof_...`).

## Headers

- `"anthropic-version": optional string`

  The version of the Claude API you want to use.

  Read more about versioning and our version history [here](https://platform.claude.com/docs/en/api/versioning?sdk=http).

- `"anthropic-beta": optional array of AnthropicBeta`

  Optional header to specify the beta version(s) you want to use.

  - `string`

  - `"computer-use-2024-10-22"`

  - `"computer-use-2025-01-24"`

  - `"output-128k-2025-02-19"`

  - `"mcp-client-2025-04-04"`

  - `"mcp-client-2025-11-20"`

  - `"dev-full-thinking-2025-05-14"`

  - `"interleaved-thinking-2025-05-14"`

  - `"code-execution-2025-05-22"`

  - `"context-1m-2025-08-07"`

  - `"context-management-2025-06-27"`

  - `"model-context-window-exceeded-2025-08-26"`

  - `"fast-mode-2026-02-01"`

  - `"output-300k-2026-03-24"`

  - `"user-profiles-2026-03-24"`

  - `"user-profiles-2026-08-18"`

  - `"user-profiles-2026-09-04"`

  - `"advisor-tool-2026-03-01"`

  - `"managed-agents-2026-04-01"`

  - `"dreaming-2026-04-21"`

  - `"thinking-token-count-2026-05-13"`

  - `"server-side-fallback-2026-06-01"`

  - `"server-side-fallback-2026-07-01"`

  - `"fallback-credit-2026-06-01"`

  - `"fallback-credit-2026-07-01"`

  - `"agent-memory-2026-07-22"`

  - `"mid-conversation-tool-changes-2026-07-01"`

  - `"compact-2026-01-12"`

  - `"computer-use-2025-11-24"`

  - `"mcp-tunnels-2026-06-22"`

  - `"structured-outputs-2025-11-13"`

  - `"task-budgets-2026-03-13"`

  - `"thinking-display-updates-2026-08-18"`

  - `"mid-conversation-output-config-2026-07-01"`

  - `"thinking-binding-controls-2026-08-01"`

  - `"mid-conversation-system-clear-at-2026-08-21"`

  - `"compact-2026-09-04"`

  - `"inline-tools-2026-09-15"`

  - `"mcp-client-2026-09-15"`

  - `"ce-plugins-2026-09-01"`

  - `"spend-limit-reads-2026-09-26"`

  - `"telemetry-destinations-2026-08-11"`

  - `"webhooks-2026-10-07"`

  - `"admin-user-sign-out-2026-10-08"`

  - `"message-threads-2026-08-12"`

  - `"analytics-usage-cost-2026-08-24"`

  - `"experimental-claude-tag-2026-10-21"`

  - `"admin-ip-allowlist-2026-10-22"`

  - `"ce-claude-code-managed-settings-2026-10-06"`

  - `"ce-connectors-2026-09-16"`

  - `"ce-project-tags-2026-10-09"`

  - `"efs-2026-10-01"`

  - `"google-managed-data-controls-2026-09-01"`

  - `"mcp-client-2026-11-21"`

  - `"platform-efs-attestation-2026-11-05"`

  - `"resumption-2026-10-08"`

  - `"thinking-display-titles-2026-12-01"`

  - `"user-profiles-billing-2026-10-01"`

- `"anthropic-workspace-id": optional string`

  Optional header to select the Workspace for this request. The value is a Workspace ID (for example, `wrkspc_011CZkZaBF1tNoB5wlCeusgy`).

  Only needed for credentials that can act on more than one Workspace. A credential that belongs to a specific Workspace may omit it; if sent, it must match that Workspace.

## Body parameters

- `action: BetaUserProfileAction`

  The action that the person who opens the URL takes.

  - `BetaUserProfileEnrollEndUserAction object`

    The end-user that the profile represents enrolls in a program.

    - `type: "enroll_end_user"`

## Returns

- `BetaUserProfileActionURL object`

  A URL to give to the person who takes the requested action.

  - `type: "user_profile_action_url"`

    Object type. Always `user_profile_action_url`.

  - `expires_at: string`

    When the URL stops working, in RFC 3339 format.

    format: date-time

  - `url: string`

    The URL to give to the person who takes the action. Anyone who holds it can open it until `expires_at`.

## Example

```bash
curl https://api.anthropic.com/v1/user_profiles/$USER_PROFILE_ID/action_urls \
    -H 'Content-Type: application/json' \
    -H 'anthropic-version: 2026-10-21' \
    -H "Authorization: Bearer $ANTHROPIC_API_KEY" \
    -d '{
          "action": {
            "type": "enroll_end_user"
          }
        }'
```

### Response (200)

```json
{
  "expires_at": "2026-03-15T10:15:00Z",
  "type": "user_profile_action_url",
  "url": "https://platform.claude.com/user-profiles/enrollment/M3J0bGJxZ2ppMnptbnB1"
}
```

## Example (Google Cloud, Anthropic managed)

```bash
curl https://claude.googleapis.com/v1/projects/$ANTHROPIC_GOOGLE_CLOUD_PROJECT/locations/global/claudeOrganization/invoke/v1/user_profiles/$USER_PROFILE_ID/action_urls \
    -H 'Content-Type: application/json' \
    -H 'anthropic-version: 2026-10-21' \
    -H "Authorization: Bearer $(gcloud auth application-default print-access-token)" \
    -d '{
          "action": {
            "type": "enroll_end_user"
          }
        }'
```