---
title: Create Agent (Amazon Bedrock)
url: https://platform.claude.com/docs/en/api/beta/bedrock/agents/create
---

# Create Agent (Amazon Bedrock)

**POST** `/anthropic/v1/agents`

Create Agent

## Headers

- `"anthropic-version": optional string`

  The version of the Claude API you want to use.

  Read more about versioning and our version history [here](https://platform.claude.com/docs/en/api/versioning?sdk=http).

- `"anthropic-beta": optional array of AnthropicBeta`

  This endpoint is in beta: requests must send `managed-agents-2026-04-01` in this header.

  - `string`

  - `"computer-use-2024-10-22"`

  - `"computer-use-2025-01-24"`

  - `"output-128k-2025-02-19"`

  - `"mcp-client-2025-04-04"`

  - `"mcp-client-2025-11-20"`

  - `"dev-full-thinking-2025-05-14"`

  - `"interleaved-thinking-2025-05-14"`

  - `"code-execution-2025-05-22"`

  - `"context-1m-2025-08-07"`

  - `"context-management-2025-06-27"`

  - `"model-context-window-exceeded-2025-08-26"`

  - `"fast-mode-2026-02-01"`

  - `"output-300k-2026-03-24"`

  - `"user-profiles-2026-03-24"`

  - `"user-profiles-2026-08-18"`

  - `"user-profiles-2026-09-04"`

  - `"advisor-tool-2026-03-01"`

  - `"managed-agents-2026-04-01"`

  - `"dreaming-2026-04-21"`

  - `"thinking-token-count-2026-05-13"`

  - `"server-side-fallback-2026-06-01"`

  - `"server-side-fallback-2026-07-01"`

  - `"fallback-credit-2026-06-01"`

  - `"fallback-credit-2026-07-01"`

  - `"agent-memory-2026-07-22"`

  - `"mid-conversation-tool-changes-2026-07-01"`

  - `"compact-2026-01-12"`

  - `"computer-use-2025-11-24"`

  - `"mcp-tunnels-2026-06-22"`

  - `"structured-outputs-2025-11-13"`

  - `"task-budgets-2026-03-13"`

  - `"thinking-display-updates-2026-08-18"`

  - `"mid-conversation-output-config-2026-07-01"`

  - `"thinking-binding-controls-2026-08-01"`

  - `"mid-conversation-system-clear-at-2026-08-21"`

  - `"compact-2026-09-04"`

  - `"inline-tools-2026-09-15"`

  - `"mcp-client-2026-09-15"`

  - `"ce-plugins-2026-09-01"`

  - `"spend-limit-reads-2026-09-26"`

  - `"telemetry-destinations-2026-08-11"`

  - `"webhooks-2026-10-07"`

  - `"admin-user-sign-out-2026-10-08"`

  - `"message-threads-2026-08-12"`

  - `"analytics-usage-cost-2026-08-24"`

  - `"experimental-claude-tag-2026-10-21"`

  - `"admin-ip-allowlist-2026-10-22"`

  - `"ce-claude-code-managed-settings-2026-10-06"`

  - `"ce-connectors-2026-09-16"`

  - `"ce-project-tags-2026-10-09"`

  - `"efs-2026-10-01"`

  - `"google-managed-data-controls-2026-09-01"`

  - `"mcp-client-2026-11-21"`

  - `"platform-efs-attestation-2026-11-05"`

  - `"resumption-2026-10-08"`

  - `"thinking-display-titles-2026-12-01"`

  - `"user-profiles-billing-2026-10-01"`

## Body parameters

- `execution_identity: BetaManagedAgentsBedrockExecutionIdentityParams`

  The IAM role, in your account, that a session of this agent can take when its create-session request names no role (see the text of `execution_identity` on create session), as an object: `{"type": "aws_role", "role_arn": "<role ARN>"}`. This field is required: if a create-agent request names no role, or an empty one, Amazon Bedrock refuses it with a 400 error. This field does not limit the roles of the agent's sessions: a create-session request can name another role. It is not the execution role of the session's sandbox. Only a caller that signs in as an IAM role can send a role, so only such a caller can create an agent.

  - `BetaManagedAgentsAWSRoleExecutionIdentityParams object`

    An AWS IAM role principal.

    - `type: "aws_role"`

    - `role_arn: string`

      The IAM role's ARN, e.g. "arn:aws:iam::123456789012:role/my-agent-runner". Maximum 2048 characters.

      maxLength: 2048, pattern: ^arn:aws(-[a-z]+)*:iam::[0-9]{12}:role/[\w+=,.@/-]+$

- `model: string or BetaManagedAgentsBedrockModelConfigParams`

  Model identifier. Amazon Bedrock takes an inference profile ID, such as `us.anthropic.claude-sonnet-5-5`. The prefix of the ID, such as `us.`, `eu.` or `global.`, decides where the model runs. Amazon Bedrock refuses these with a 400 error: a Claude model name (`claude-sonnet-5-5`), an ID with no geography prefix (`anthropic.claude-sonnet-5-5`) and an inference profile ARN. Send the inference profile ID as a string, or as `id` in an object.

  - `string`

  - `BetaManagedAgentsBedrockModelConfigParams object`

    An object that defines additional configuration control over model use

    - `id: string`

      The inference profile ID of the model, such as `us.anthropic.claude-sonnet-5-5`.

      minLength: 1, maxLength: 256

    - `effort: optional "low" or "medium" or "high" or 2 more or BetaManagedAgentsEffortLow or BetaManagedAgentsEffortMedium or 3 more or null`

      How hard Claude works on each inference call. Accepts a bare level string (`"high"`) or `{"type": "high"}`. When omitted, the model's default level applies, if the model has one. An agent update that omits it and sends the stored model ID keeps the stored level, if the model still accepts that level.

      - `"low"`

        Low effort. Favors latency over reasoning depth.

      - `"medium"`

        Medium effort. Balances latency and reasoning depth.

      - `"high"`

        High effort. Favors reasoning depth.

      - `"xhigh"`

        Extra-high effort. Not all models accept this level.

      - `"max"`

        Maximum effort. Favors reasoning depth over latency.

      - `BetaManagedAgentsEffortLow object`

        Low effort. Favors latency over reasoning depth.

        - `type: "low"`

      - `BetaManagedAgentsEffortMedium object`

        Medium effort. Balances latency and reasoning depth.

        - `type: "medium"`

      - `BetaManagedAgentsEffortHigh object`

        High effort. Favors reasoning depth.

        - `type: "high"`

      - `BetaManagedAgentsEffortXHigh object`

        Extra-high effort. Not all models accept this level.

        - `type: "xhigh"`

      - `BetaManagedAgentsEffortMax object`

        Maximum effort. Favors reasoning depth over latency.

        - `type: "max"`

- `name: string`

  Human-readable name for the agent.

  minLength: 1, maxLength: 256

- `description: optional string or null`

  Description of what the agent does.

  maxLength: 2048

- `mcp_servers: optional array of BetaManagedAgentsGatewayMCPServerParams or null`

  MCP servers this agent connects to. Maximum 20. Names must be unique within the array. Every server must be referenced by an `mcp_toolset` in `tools`; unreferenced servers are rejected. Null is treated as an empty array.

  - `BetaManagedAgentsAWSAgentCoreGatewayMCPServerParams object`

    MCP server connection through an Amazon Bedrock AgentCore gateway.

    - `type: "aws_agentcore_gateway"`

    - `gateway_arn: string`

      ARN of the gateway. Each server of an agent names a different gateway.

      minLength: 1, maxLength: 2048, pattern: ^arn:aws:bedrock-agentcore:[a-z]{2}(-[a-z]+)+-[0-9]:[0-9]{12}:gateway/([0-9a-z]-?){1,48}-[0-9a-z]{10}$

    - `name: string`

      Unique name for this server, referenced by mcp_toolset configurations. 1-255 characters.

      minLength: 1, maxLength: 255

- `metadata: optional map[string]`

  Arbitrary key-value metadata. Maximum 16 pairs, keys up to 64 chars, values up to 512 chars.

- `multiagent: optional BetaManagedAgentsBedrockMultiagentParams or null`

  Multiagent orchestration configuration. Amazon Bedrock supports only the `coordinator` type: a request with any other type fails with a 400 error.

  - `BetaManagedAgentsBedrockMultiagentCoordinatorParams object`

    A coordinator topology: the session's primary thread orchestrates work by spawning session threads, each running an agent drawn from the `agents` roster.

    - `type: "coordinator"`

    - `agents: array of BetaManagedAgentsBedrockMultiagentRosterEntryParams`

      Agents the coordinator may spawn as session threads. 1–20 entries. Each entry is an agent ID string, a versioned `{"type":"agent","id","version"}` reference, or `{"type":"self"}` to allow recursive self-invocation. Entries must reference distinct agents (after resolving `self` and string forms); at most one `self`. No two entries can name agents with the same name, in any letter case. Referenced agents must exist, must not be archived, and must not themselves have `multiagent` set (depth limit 1).

      - `string`

      - `BetaManagedAgentsAgentParams object`

        Specification for an Agent. Provide a specific `version` or use the short-form `agent="agent_id"` for the most recent version

        - `type: "agent"`

        - `id: string`

          The `agent` ID.

          minLength: 1, maxLength: 128

        - `version: optional number`

          The specific `agent` version to use. Omit to use the latest version. Must be at least 1 if specified.

          format: int32

      - `BetaManagedAgentsMultiagentSelfParams object`

        Sentinel roster entry meaning "the agent that owns this configuration". Resolved server-side to a concrete agent reference.

        - `type: "self"`

- `skills: optional array of BetaManagedAgentsSandboxSkillParams or null`

  Folders of skills available to the agent. Maximum 20. Null is treated as an empty array.

  - `BetaManagedAgentsSandboxPathSkillParams object`

    A folder in the session's sandbox that contains skills. The session's agent must have the `read` tool enabled.

    - `type: "sandbox_path"`

    - `path: string`

      Absolute path of the folder. Up to 1024 printable ASCII characters, with no ".." segment and no template variable. Not `/mnt/memory` or anything under it, because sessions write there.

      minLength: 1, maxLength: 1024, pattern: ^/[\x20-\x7E]*$

  - `BetaManagedAgentsS3MountSkillParams object`

    An S3 folder that contains skills. It is mounted read-only at `mount_path` each time the session's sandbox starts. If S3 folders and files are not turned on for your account, any request that names this entry fails with a 400 error: ask your AWS contact. The session's `environment_id` must name an AgentCore Runtime on platform version V2, or an endpoint of one, and that runtime's image must be able to mount S3 folders (the Claude Managed Agents for Amazon Bedrock guide shows how to build one). Otherwise the create-session request fails with a 400 error, or every start of the sandbox fails with `s3_mount_error`. The session's agent must have the `read` tool enabled. The sandbox's execution role must be able to list and read the folder. That role is not the one in `execution_identity`.

    - `type: "s3_mount"`

    - `mount_path: string`

      Where the folder is mounted in the sandbox: a path under `/mnt/` of letters, digits, `.`, `_`, `-` and `/`, with no empty, "." or ".." segment and no trailing `/`. Up to 1024 characters, and up to 255 characters in each segment. A segment is the text between two `/`, or the text after the last `/`. Not `/mnt/workspace`, `/mnt/memory`, or anything under either.

      maxLength: 1024, pattern: ^/mnt(/[A-Za-z0-9._-]+)+$

    - `region: string`

      AWS Region of the bucket, such as `us-east-1`.

      minLength: 1, maxLength: 32, pattern: ^[a-z]{2}(-[a-z]+)+-[0-9]+$

    - `s3_uri: string`

      The S3 folder, as `s3://bucket/folder/` with one or more folder names. Up to 1024 characters, with any `{session_id}` filled in. The bucket must be a general purpose bucket. Use the bucket's name, not an access point alias. A folder name can be the template variable `{session_id}`. Send those characters as written: the service replaces them with each session's own ID when that session is created.

      maxLength: 1024, pattern: ^s3://[a-z0-9][a-z0-9.-]{1,61}[a-z0-9](/(\{session_id\}|[A-Za-z0-9][A-Za-z0-9._-]{0,254}))+/?$

- `system: optional string or null`

  System prompt for the agent.

  maxLength: 100000

- `tools: optional array of BetaManagedAgentsBedrockAgentToolParams or null`

  Tool configurations available to the agent. Maximum 256. Null is treated as an empty array. `web_fetch` and `web_search` are not supported on Amazon Bedrock: a `configs` entry that names either fails with a 400 error.

  - `BetaManagedAgentsAgentToolset20260401Params object`

    Configuration for built-in agent tools. Use this to enable or disable groups of tools available to the agent.

    - `type: "agent_toolset_20260401"`

    - `configs: optional array of BetaManagedAgentsAgentToolConfigParams`

      Per-tool configuration overrides.

      - `BetaManagedAgentsBashToolConfigParams object`

        Configuration override for the bash tool.

        - `type: optional "bash"`

        - `name: "bash"`

          Must be "bash".

        - `enabled: optional boolean or null`

          Whether this tool is enabled and available to Claude. Overrides the default_config setting.

        - `permission_policy: optional BetaManagedAgentsAlwaysAllowPolicy or BetaManagedAgentsAlwaysAskPolicy or BetaManagedAgentsAutoPolicy or null`

          Permission policy for this tool. Controls whether tool calls are auto-approved or require confirmation.

          - `BetaManagedAgentsAlwaysAllowPolicy object`

            Tool calls are automatically approved without user confirmation.

            - `type: "always_allow"`

          - `BetaManagedAgentsAlwaysAskPolicy object`

            Tool calls require user confirmation before execution.

            - `type: "always_ask"`

          - `BetaManagedAgentsAutoPolicy object`

            The server decides each tool call individually: it judges, from the tool, its input, and the session content so far, whether the call is safe to execute or high-risk, and evaluates it to allow when judged safe and to deny when judged high-risk. A call the server cannot reach a judgement on evaluates to ask, or for some causes to deny, for example when the organization is out of credits or has reached a spend limit.

            - `type: "auto"`

      - `BetaManagedAgentsEditToolConfigParams object`

        Configuration override for the edit tool.

        - `type: optional "edit"`

        - `name: "edit"`

          Must be "edit".

        - `enabled: optional boolean or null`

          Whether this tool is enabled and available to Claude. Overrides the default_config setting.

        - `permission_policy: optional BetaManagedAgentsAlwaysAllowPolicy or BetaManagedAgentsAlwaysAskPolicy or BetaManagedAgentsAutoPolicy or null`

          Permission policy for this tool. Controls whether tool calls are auto-approved or require confirmation.

          - `BetaManagedAgentsAlwaysAllowPolicy object`

            Tool calls are automatically approved without user confirmation.

          - `BetaManagedAgentsAlwaysAskPolicy object`

            Tool calls require user confirmation before execution.

          - `BetaManagedAgentsAutoPolicy object`

            The server decides each tool call individually: it judges, from the tool, its input, and the session content so far, whether the call is safe to execute or high-risk, and evaluates it to allow when judged safe and to deny when judged high-risk. A call the server cannot reach a judgement on evaluates to ask, or for some causes to deny, for example when the organization is out of credits or has reached a spend limit.

      - `BetaManagedAgentsReadToolConfigParams object`

        Configuration override for the read tool.

        - `type: optional "read"`

        - `name: "read"`

          Must be "read".

        - `enabled: optional boolean or null`

          Whether this tool is enabled and available to Claude. Overrides the default_config setting.

        - `permission_policy: optional BetaManagedAgentsAlwaysAllowPolicy or BetaManagedAgentsAlwaysAskPolicy or BetaManagedAgentsAutoPolicy or null`

          Permission policy for this tool. Controls whether tool calls are auto-approved or require confirmation.

          - `BetaManagedAgentsAlwaysAllowPolicy object`

            Tool calls are automatically approved without user confirmation.

          - `BetaManagedAgentsAlwaysAskPolicy object`

            Tool calls require user confirmation before execution.

          - `BetaManagedAgentsAutoPolicy object`

            The server decides each tool call individually: it judges, from the tool, its input, and the session content so far, whether the call is safe to execute or high-risk, and evaluates it to allow when judged safe and to deny when judged high-risk. A call the server cannot reach a judgement on evaluates to ask, or for some causes to deny, for example when the organization is out of credits or has reached a spend limit.

      - `BetaManagedAgentsWriteToolConfigParams object`

        Configuration override for the write tool.

        - `type: optional "write"`

        - `name: "write"`

          Must be "write".

        - `enabled: optional boolean or null`

          Whether this tool is enabled and available to Claude. Overrides the default_config setting.

        - `permission_policy: optional BetaManagedAgentsAlwaysAllowPolicy or BetaManagedAgentsAlwaysAskPolicy or BetaManagedAgentsAutoPolicy or null`

          Permission policy for this tool. Controls whether tool calls are auto-approved or require confirmation.

          - `BetaManagedAgentsAlwaysAllowPolicy object`

            Tool calls are automatically approved without user confirmation.

          - `BetaManagedAgentsAlwaysAskPolicy object`

            Tool calls require user confirmation before execution.

          - `BetaManagedAgentsAutoPolicy object`

            The server decides each tool call individually: it judges, from the tool, its input, and the session content so far, whether the call is safe to execute or high-risk, and evaluates it to allow when judged safe and to deny when judged high-risk. A call the server cannot reach a judgement on evaluates to ask, or for some causes to deny, for example when the organization is out of credits or has reached a spend limit.

      - `BetaManagedAgentsGlobToolConfigParams object`

        Configuration override for the glob tool.

        - `type: optional "glob"`

        - `name: "glob"`

          Must be "glob".

        - `enabled: optional boolean or null`

          Whether this tool is enabled and available to Claude. Overrides the default_config setting.

        - `permission_policy: optional BetaManagedAgentsAlwaysAllowPolicy or BetaManagedAgentsAlwaysAskPolicy or BetaManagedAgentsAutoPolicy or null`

          Permission policy for this tool. Controls whether tool calls are auto-approved or require confirmation.

          - `BetaManagedAgentsAlwaysAllowPolicy object`

            Tool calls are automatically approved without user confirmation.

          - `BetaManagedAgentsAlwaysAskPolicy object`

            Tool calls require user confirmation before execution.

          - `BetaManagedAgentsAutoPolicy object`

            The server decides each tool call individually: it judges, from the tool, its input, and the session content so far, whether the call is safe to execute or high-risk, and evaluates it to allow when judged safe and to deny when judged high-risk. A call the server cannot reach a judgement on evaluates to ask, or for some causes to deny, for example when the organization is out of credits or has reached a spend limit.

      - `BetaManagedAgentsGrepToolConfigParams object`

        Configuration override for the grep tool.

        - `type: optional "grep"`

        - `name: "grep"`

          Must be "grep".

        - `enabled: optional boolean or null`

          Whether this tool is enabled and available to Claude. Overrides the default_config setting.

        - `permission_policy: optional BetaManagedAgentsAlwaysAllowPolicy or BetaManagedAgentsAlwaysAskPolicy or BetaManagedAgentsAutoPolicy or null`

          Permission policy for this tool. Controls whether tool calls are auto-approved or require confirmation.

          - `BetaManagedAgentsAlwaysAllowPolicy object`

            Tool calls are automatically approved without user confirmation.

          - `BetaManagedAgentsAlwaysAskPolicy object`

            Tool calls require user confirmation before execution.

          - `BetaManagedAgentsAutoPolicy object`

            The server decides each tool call individually: it judges, from the tool, its input, and the session content so far, whether the call is safe to execute or high-risk, and evaluates it to allow when judged safe and to deny when judged high-risk. A call the server cannot reach a judgement on evaluates to ask, or for some causes to deny, for example when the organization is out of credits or has reached a spend limit.

      - `BetaManagedAgentsWebFetchToolConfigParams object`

        Configuration override for the web_fetch tool.

        - `type: optional "web_fetch"`

        - `name: "web_fetch"`

          Must be "web_fetch".

        - `allowed_domains: optional array of string`

          Only fetch URLs whose host is one of these domains or a subdomain of one. Each entry is a plain hostname like "docs.example.com" (no scheme, port, or path). At most 64 entries; an empty list is rejected (omit the field instead). Cannot be combined with blocked_domains.

        - `blocked_domains: optional array of string`

          Never fetch URLs whose host is one of these domains or a subdomain of one. Each entry is a plain hostname like "ads.example.com" (no scheme, port, or path). At most 64 entries; an empty list is rejected (omit the field instead). Cannot be combined with allowed_domains.

        - `enabled: optional boolean or null`

          Whether this tool is enabled and available to Claude. Overrides the default_config setting.

        - `max_content_tokens: optional number or null`

          Maximum number of tokens of fetched text content to include in context per call. Does not apply to binary content such as PDFs.

          format: int32

        - `permission_policy: optional BetaManagedAgentsAlwaysAllowPolicy or BetaManagedAgentsAlwaysAskPolicy or BetaManagedAgentsAutoPolicy or null`

          Permission policy for this tool. Controls whether tool calls are auto-approved or require confirmation.

          - `BetaManagedAgentsAlwaysAllowPolicy object`

            Tool calls are automatically approved without user confirmation.

          - `BetaManagedAgentsAlwaysAskPolicy object`

            Tool calls require user confirmation before execution.

          - `BetaManagedAgentsAutoPolicy object`

            The server decides each tool call individually: it judges, from the tool, its input, and the session content so far, whether the call is safe to execute or high-risk, and evaluates it to allow when judged safe and to deny when judged high-risk. A call the server cannot reach a judgement on evaluates to ask, or for some causes to deny, for example when the organization is out of credits or has reached a spend limit.

        - `url_sources: optional BetaManagedAgentsWebFetchURLSourcesParams or null`

          Which sources contribute URLs the tool may fetch. Omit to allow every source.

          - `client_tool_results: optional BetaManagedAgentsWebFetchURLSourceToolFilterParams or null`

            Which custom tools' results contribute URLs that may be fetched: "all" (the default), "none", or an only or except list. Each name in a list must be a custom tool in the same tools array.

            - `BetaManagedAgentsWebFetchURLSourceShorthand = "all" or "none"`

              String form of a url_sources value that has no field other than its type: "all" means {"type": "all"} and "none" means {"type": "none"}.

              - `"all"`

              - `"none"`

            - `BetaManagedAgentsWebFetchURLSourceToolFilter = BetaManagedAgentsWebFetchURLSourceAll or BetaManagedAgentsWebFetchURLSourceNone or BetaManagedAgentsWebFetchURLSourceOnly or BetaManagedAgentsWebFetchURLSourceExcept`

              Which tools' results contribute URLs that may be fetched.

              - `BetaManagedAgentsWebFetchURLSourceAll object`

                Every URL from this source may be fetched. This is the default.

                - `type: "all"`

              - `BetaManagedAgentsWebFetchURLSourceNone object`

                This source contributes no URLs that may be fetched.

                - `type: "none"`

              - `BetaManagedAgentsWebFetchURLSourceOnly object`

                Only the named tools' results contribute URLs that may be fetched.

                - `type: "only"`

                - `tools: array of BetaManagedAgentsWebFetchURLSourceToolReference`

                  The tools whose results contribute. Between 1 and 128 entries, each with a different name. An empty list is rejected; use "none" to allow no tool's results.

                  - `type: "tool_reference"`

                    Must be "tool_reference".

                  - `name: string`

                    Name of the tool. Compared exactly, so upper and lower case letters are different.

                    minLength: 1, maxLength: 128

              - `BetaManagedAgentsWebFetchURLSourceExcept object`

                Every tool's results contribute URLs that may be fetched, except the named tools' results.

                - `type: "except"`

                - `tools: array of BetaManagedAgentsWebFetchURLSourceToolReference`

                  The tools whose results do not contribute. Between 1 and 128 entries, each with a different name. An empty list is rejected; use "all" to leave out no tool's results.

                  - `type: "tool_reference"`

                    Must be "tool_reference".

                  - `name: string`

                    Name of the tool. Compared exactly, so upper and lower case letters are different.

                    minLength: 1, maxLength: 128

          - `server_tool_results: optional BetaManagedAgentsWebFetchURLSourceToolFilterParams or null`

            Which of the web_search and web_fetch tools' results contribute URLs that may be fetched: "all" (the default), "none", or an only or except list. Each name in a list must be "web_search" or "web_fetch".

          - `user_input: optional BetaManagedAgentsWebFetchURLSourceUserInputParams or null`

            Whether URLs in the text of user messages may be fetched: "all" (the default) or "none".

            - `BetaManagedAgentsWebFetchURLSourceShorthand = "all" or "none"`

              String form of a url_sources value that has no field other than its type: "all" means {"type": "all"} and "none" means {"type": "none"}.

            - `BetaManagedAgentsWebFetchURLSourceUserInput = BetaManagedAgentsWebFetchURLSourceAll or BetaManagedAgentsWebFetchURLSourceNone`

              Whether URLs in the text of user messages may be fetched.

              - `BetaManagedAgentsWebFetchURLSourceAll object`

                Every URL from this source may be fetched. This is the default.

              - `BetaManagedAgentsWebFetchURLSourceNone object`

                This source contributes no URLs that may be fetched.

      - `BetaManagedAgentsWebSearchToolConfigParams object`

        Configuration override for the web_search tool.

        - `type: optional "web_search"`

        - `name: "web_search"`

          Must be "web_search".

        - `allowed_domains: optional array of string`

          Only return search results whose host is one of these domains or a subdomain of one. Each entry is a plain hostname like "docs.example.com" (no scheme or port; an optional path suffix is accepted). At most 64 entries; an empty list is rejected (omit the field instead). Cannot be combined with blocked_domains.

        - `blocked_domains: optional array of string`

          Never return search results whose host is one of these domains or a subdomain of one. Each entry is a plain hostname like "ads.example.com" (no scheme or port; an optional path suffix is accepted). At most 64 entries; an empty list is rejected (omit the field instead). Cannot be combined with allowed_domains.

        - `enabled: optional boolean or null`

          Whether this tool is enabled and available to Claude. Overrides the default_config setting.

        - `permission_policy: optional BetaManagedAgentsAlwaysAllowPolicy or BetaManagedAgentsAlwaysAskPolicy or BetaManagedAgentsAutoPolicy or null`

          Permission policy for this tool. Controls whether tool calls are auto-approved or require confirmation.

          - `BetaManagedAgentsAlwaysAllowPolicy object`

            Tool calls are automatically approved without user confirmation.

          - `BetaManagedAgentsAlwaysAskPolicy object`

            Tool calls require user confirmation before execution.

          - `BetaManagedAgentsAutoPolicy object`

            The server decides each tool call individually: it judges, from the tool, its input, and the session content so far, whether the call is safe to execute or high-risk, and evaluates it to allow when judged safe and to deny when judged high-risk. A call the server cannot reach a judgement on evaluates to ask, or for some causes to deny, for example when the organization is out of credits or has reached a spend limit.

        - `user_location: optional BetaManagedAgentsUserLocation or null`

          Approximate user location for search result localization.

          - `type: "approximate"`

            Location precision. Only "approximate" is supported.

          - `city: optional string or null`

            City name.

            minLength: 1, maxLength: 255

          - `country: optional string or null`

            Two-letter ISO 3166-1 country code, uppercase.

            pattern: ^[A-Z]{2}$

          - `region: optional string or null`

            Region or state name.

            minLength: 1, maxLength: 255

          - `timezone: optional string or null`

            IANA timezone identifier, e.g. "America/Los_Angeles".

            minLength: 1, maxLength: 255

    - `default_config: optional BetaManagedAgentsAgentToolsetDefaultConfigParams or null`

      Default configuration applied to all tools in this set.

      - `enabled: optional boolean or null`

        Whether tools are enabled and available to Claude by default. Defaults to true if not specified.

      - `permission_policy: optional BetaManagedAgentsAlwaysAllowPolicy or BetaManagedAgentsAlwaysAskPolicy or BetaManagedAgentsAutoPolicy or null`

        Default permission policy for tools. Controls whether tool calls are auto-approved or require confirmation.

        - `BetaManagedAgentsAlwaysAllowPolicy object`

          Tool calls are automatically approved without user confirmation.

        - `BetaManagedAgentsAlwaysAskPolicy object`

          Tool calls require user confirmation before execution.

        - `BetaManagedAgentsAutoPolicy object`

          The server decides each tool call individually: it judges, from the tool, its input, and the session content so far, whether the call is safe to execute or high-risk, and evaluates it to allow when judged safe and to deny when judged high-risk. A call the server cannot reach a judgement on evaluates to ask, or for some causes to deny, for example when the organization is out of credits or has reached a spend limit.

  - `BetaManagedAgentsMCPToolsetParams object`

    Configuration for tools from an MCP server defined in `mcp_servers`.

    - `type: "mcp_toolset"`

    - `mcp_server_name: string`

      Name of the MCP server. Must match a server name from the mcp_servers array. 1-255 characters.

      minLength: 1, maxLength: 255

    - `configs: optional array of BetaManagedAgentsMCPToolConfigParams`

      Per-tool configuration overrides.

      - `name: string`

        Name of the MCP tool to configure. 1-128 characters.

        minLength: 1, maxLength: 128

      - `enabled: optional boolean or null`

        Whether this tool is enabled. Overrides the `default_config` setting.

      - `permission_policy: optional BetaManagedAgentsAlwaysAllowPolicy or BetaManagedAgentsAlwaysAskPolicy or BetaManagedAgentsAutoPolicy or null`

        Permission policy for this tool. Overrides the `default_config` setting.

        - `BetaManagedAgentsAlwaysAllowPolicy object`

          Tool calls are automatically approved without user confirmation.

        - `BetaManagedAgentsAlwaysAskPolicy object`

          Tool calls require user confirmation before execution.

        - `BetaManagedAgentsAutoPolicy object`

          The server decides each tool call individually: it judges, from the tool, its input, and the session content so far, whether the call is safe to execute or high-risk, and evaluates it to allow when judged safe and to deny when judged high-risk. A call the server cannot reach a judgement on evaluates to ask, or for some causes to deny, for example when the organization is out of credits or has reached a spend limit.

    - `default_config: optional BetaManagedAgentsMCPToolsetDefaultConfigParams or null`

      Default configuration for all tools from this server.

      - `enabled: optional boolean or null`

        Whether tools are enabled by default. Defaults to true if not specified.

      - `permission_policy: optional BetaManagedAgentsAlwaysAllowPolicy or BetaManagedAgentsAlwaysAskPolicy or BetaManagedAgentsAutoPolicy or null`

        Default permission policy for tools from this server.

        - `BetaManagedAgentsAlwaysAllowPolicy object`

          Tool calls are automatically approved without user confirmation.

        - `BetaManagedAgentsAlwaysAskPolicy object`

          Tool calls require user confirmation before execution.

        - `BetaManagedAgentsAutoPolicy object`

          The server decides each tool call individually: it judges, from the tool, its input, and the session content so far, whether the call is safe to execute or high-risk, and evaluates it to allow when judged safe and to deny when judged high-risk. A call the server cannot reach a judgement on evaluates to ask, or for some causes to deny, for example when the organization is out of credits or has reached a spend limit.

  - `BetaManagedAgentsCustomToolParams object`

    A custom tool that the API client runs rather than the agent. Calls reach the client as `agent.custom_tool_use` events, and each event says what the client does next. The tool's `permission_policy` sets how the server decides each call: it allows the call (`always_allow`), asks for a `user.tool_confirmation` first (`always_ask`), or judges each call and can allow it, ask or refuse it (`auto`).

    - `type: "custom"`

    - `description: string`

      Description of what the tool does, shown to the agent to help it decide when to use the tool.

      minLength: 1

    - `input_schema: BetaManagedAgentsCustomToolInputSchema`

      JSON Schema defining the expected input parameters for the tool.

      - `type: "object"`

      - `properties: optional map[unknown] or null`

      - `required: optional array of string or null`

    - `name: string`

      Unique name for the tool. 1-128 characters; letters, digits, underscores, and hyphens.

      minLength: 1, maxLength: 128, pattern: ^[a-zA-Z0-9_-]{1,128}$

    - `permission_policy: optional BetaManagedAgentsAlwaysAllowPolicy or BetaManagedAgentsAlwaysAskPolicy or BetaManagedAgentsAutoPolicy or null`

      Permission policy for this tool, evaluated by the server for each call. The decision is in `evaluated_permission` on the call's `agent.custom_tool_use` event. On allow the client runs the tool and sends `user.custom_tool_result`. On ask the client first answers with `user.tool_confirmation` naming the event id and, if it allowed the call, runs the tool and sends `user.custom_tool_result` for the same id. On deny the client does not run the tool: the server closes the call with an error result itself, any result the client sends for that id has no effect, and the agent continues. Defaults to always_allow.

      - `BetaManagedAgentsAlwaysAllowPolicy object`

        Tool calls are automatically approved without user confirmation.

      - `BetaManagedAgentsAlwaysAskPolicy object`

        Tool calls require user confirmation before execution.

      - `BetaManagedAgentsAutoPolicy object`

        The server decides each tool call individually: it judges, from the tool, its input, and the session content so far, whether the call is safe to execute or high-risk, and evaluates it to allow when judged safe and to deny when judged high-risk. A call the server cannot reach a judgement on evaluates to ask, or for some causes to deny, for example when the organization is out of credits or has reached a spend limit.

  - `BetaManagedAgentsMemoryToolset20261030Params object`

    Gives an agent the memory tools, through which it reads and writes the memory stores attached to its session. An entry with `type` alone enables every memory tool with `always_allow`.

    A thread is offered a memory tool only if its own agent's entry enables it and the session has a `memory_store` resource. A writing tool also needs a store attached `read_write`.

    - `type: "memory_toolset_20261030"`

    - `configs: optional array of BetaManagedAgentsMemoryToolConfigParams or null`

      Per-tool configuration overrides. Null is treated as an empty array.

      - `type: optional BetaManagedAgentsMemoryToolName`

        Optional. Must equal `name`.

        - `"memory_list"`

        - `"memory_read"`

        - `"memory_search"`

        - `"memory_write"`

        - `"memory_str_replace"`

        - `"memory_append"`

        - `"memory_delete"`

      - `name: BetaManagedAgentsMemoryToolName`

        The memory tool this entry configures. At most one entry per tool.

      - `enabled: optional boolean or null`

        Whether this tool is enabled and available to Claude. Overrides the default_config setting.

      - `permission_policy: optional BetaManagedAgentsAlwaysAllowPolicy or BetaManagedAgentsAlwaysAskPolicy or BetaManagedAgentsAutoPolicy or null`

        Permission policy for this tool. Overrides the default_config setting.

        - `BetaManagedAgentsAlwaysAllowPolicy object`

          Tool calls are automatically approved without user confirmation.

        - `BetaManagedAgentsAlwaysAskPolicy object`

          Tool calls require user confirmation before execution.

        - `BetaManagedAgentsAutoPolicy object`

          The server decides each tool call individually: it judges, from the tool, its input, and the session content so far, whether the call is safe to execute or high-risk, and evaluates it to allow when judged safe and to deny when judged high-risk. A call the server cannot reach a judgement on evaluates to ask, or for some causes to deny, for example when the organization is out of credits or has reached a spend limit.

    - `default_config: optional BetaManagedAgentsAgentToolsetDefaultConfigParams or null`

      Default configuration applied to all tools in this set. Defaults: `enabled` true, `permission_policy` `always_allow`.

## Returns

- `BetaManagedAgentsBedrockAgent object`

  A Managed Agents `agent` on Amazon Bedrock.

  - `type: "agent"`

  - `id: string`

    Unique identifier of the agent.

    pattern: ^agent_(local_)?01[1-9A-HJ-NP-Za-km-z]{22}$

  - `archived_at: string or null`

    When the agent was archived. Null if not archived.

    format: date-time

  - `created_at: string`

    When version 1 was created. The same on every version.

    format: date-time

  - `created_by: BetaManagedAgentsCallerIdentity or null`

    The caller that created the agent. The same on every version. Null when no creator was recorded.

    - `BetaManagedAgentsPersonActor object`

      A person who signed in through an identity provider.

      - `type: "person_actor"`

      - `issuer: string`

        The person's identity provider.

        maxLength: 512

      - `subject: string`

        The person's subject at that identity provider.

        maxLength: 1024

    - `BetaManagedAgentsRoleActor object`

      An IAM role.

      - `type: "role_actor"`

      - `arn: string`

        The IAM role's ARN.

        maxLength: 768

      - `role_id: string`

        The IAM role's unique ID.

        maxLength: 128

    - `BetaManagedAgentsIAMUserActor object`

      An IAM user.

      - `type: "iam_user_actor"`

      - `arn: string`

        The IAM user's ARN at the time of the request. Renaming the user changes its ARN and not its ID.

        maxLength: 768

      - `iam_user_id: string`

        The IAM user's unique ID.

        maxLength: 128

    - `BetaManagedAgentsRootUserActor object`

      The root user of an AWS account.

      - `type: "root_user_actor"`

      - `arn: string`

        The root user's ARN.

        maxLength: 768

  - `description: string or null`

    Description of what the agent does. Null until set.

  - `mcp_servers: array of BetaManagedAgentsGatewayMCPServer`

    MCP servers the agent connects to.

    - `BetaManagedAgentsAWSAgentCoreGatewayMCPServer object`

      MCP server connection through an Amazon Bedrock AgentCore gateway as returned in API responses.

      - `type: "aws_agentcore_gateway"`

      - `gateway_arn: string`

        ARN of the gateway.

      - `name: string`

        Unique name of this server, referenced by mcp_toolset configurations.

  - `metadata: map[string]`

    Arbitrary key-value metadata.

  - `model: BetaManagedAgentsModelConfig`

    Model the agent uses.

    - `id: BetaManagedAgentsModel`

      The model that will power your agent.

      See [models](https://docs.anthropic.com/en/docs/models-overview) for additional details and options.

      - `"claude-opus-5-6"`

        Powerful intelligence for coding, knowledge work, and long-running agents

      - `"claude-sonnet-5-6"`

        Efficient model for coding and agents

      - `"claude-fable-5-2"`

        Built for the most ambitious work in coding, enterprise workflows, and the sciences

      - `"claude-haiku-5-5"`

        Fastest model for high-volume, real-time tasks

      - `"claude-sonnet-5-5"`

        Efficient model for coding and agents

      - `"claude-opus-5-5"`

        Powerful intelligence for coding, knowledge work, and long-running agents

      - `"claude-fable-5-1"`

        Frontier intelligence for ambitious tasks across coding, scientific discovery, and enterprise workflows

      - `"claude-sonnet-5"`

        Efficient model for coding and agents

      - `"claude-fable-5"`

        Next generation of intelligence for the hardest knowledge work and coding problems

      - `"claude-opus-5"`

        Powerful intelligence for long-running agents and coding

      - `"claude-opus-4-8"`

        Powerful intelligence for long-running agents and coding

      - `"claude-opus-4-7"`

        Powerful intelligence for long-running agents and coding

      - `"claude-opus-4-6"`

        Powerful intelligence for long-running agents and coding

      - `"claude-sonnet-4-6"`

        Best combination of speed and intelligence

      - `"claude-haiku-4-5"`

      - `"claude-haiku-4-5-20251001"`

      - `"claude-opus-4-5"`

        **Deprecated**: Will reach end-of-life on January 22, 2027. Please migrate to claude-opus-5-5. Visit https://docs.anthropic.com/en/docs/resources/model-deprecations for more information.

        Powerful intelligence for long-running agents and coding

      - `"claude-opus-4-5-20251101"`

        **Deprecated**: Will reach end-of-life on January 22, 2027. Please migrate to claude-opus-5-5. Visit https://docs.anthropic.com/en/docs/resources/model-deprecations for more information.

        Powerful intelligence for long-running agents and coding

      - `string`

    - `effort: optional BetaManagedAgentsEffortLow or BetaManagedAgentsEffortMedium or BetaManagedAgentsEffortHigh or 2 more`

      How hard Claude works on each inference call. One of `low`, `medium`, `high`, `xhigh`, `max`. Always present; resolved to the per-model default at save time when not supplied.

      - `BetaManagedAgentsEffortLow object`

        Low effort. Favors latency over reasoning depth.

        - `type: "low"`

      - `BetaManagedAgentsEffortMedium object`

        Medium effort. Balances latency and reasoning depth.

        - `type: "medium"`

      - `BetaManagedAgentsEffortHigh object`

        High effort. Favors reasoning depth.

        - `type: "high"`

      - `BetaManagedAgentsEffortXHigh object`

        Extra-high effort. Not all models accept this level.

        - `type: "xhigh"`

      - `BetaManagedAgentsEffortMax object`

        Maximum effort. Favors reasoning depth over latency.

        - `type: "max"`

    - `inference_geo: optional string`

      Geographic region for model inference. When unset, requests fall through to the workspace's default_inference_geo.

    - `speed: optional "standard" or "fast"`

      Inference speed mode. `fast` provides significantly faster output token generation at premium pricing. Defaults to `standard`. Not all models support `fast`; invalid combinations are rejected at create time.

      - `"standard"`

      - `"fast"`

  - `multiagent: BetaManagedAgentsBedrockMultiagent or null`

    Multiagent orchestration configuration. Null when the agent is single-threaded.

    - `BetaManagedAgentsBedrockMultiagentCoordinator object`

      Resolved coordinator topology with a concrete agent roster.

      - `type: "coordinator"`

      - `agents: array of BetaManagedAgentsBedrockMultiagentRosterEntry`

        Agents the coordinator may spawn as session threads, each resolved to a specific version.

        - `BetaManagedAgentsAgentReference object`

          A resolved agent reference with a concrete version.

          - `type: "agent"`

          - `id: string`

          - `version: number`

            format: int32

  - `name: string`

    Human-readable name of the agent.

  - `resource_arn: string or null`

    ARN of the agent itself, not of an IAM role. It never changes. Null for an agent that was created without one.

    maxLength: 512

  - `skills: array of BetaManagedAgentsSandboxSkill`

    Folders of skills available to the agent.

    - `BetaManagedAgentsSandboxPathSkill object`

      A folder in the session's sandbox that contains skills, as returned in API responses.

      - `type: "sandbox_path"`

      - `path: string`

        Absolute path of the folder.

    - `BetaManagedAgentsS3MountSkill object`

      An S3 folder that contains skills, as returned in API responses.

      - `type: "s3_mount"`

      - `mount_path: string`

        Where the folder is mounted in the sandbox.

      - `region: string`

        AWS Region of the bucket.

      - `s3_uri: string`

        The S3 folder, with exactly one trailing `/`. `{session_id}` is returned as written.

  - `system: string or null`

    System prompt. Null until set.

  - `tools: array of BetaManagedAgentsBedrockAgentTool`

    Tool configurations available to the agent, with every default filled in.

    - `BetaManagedAgentsAgentToolset20260401 object`

      - `type: "agent_toolset_20260401"`

      - `configs: array of BetaManagedAgentsAgentToolConfig`

        - `BetaManagedAgentsBashToolConfig object`

          Configuration for the bash tool.

          - `type: "bash"`

          - `enabled: boolean`

          - `name: "bash"`

          - `permission_policy: BetaManagedAgentsAlwaysAllowPolicy or BetaManagedAgentsAlwaysAskPolicy or BetaManagedAgentsAutoPolicy`

            Permission policy for tool execution.

            - `BetaManagedAgentsAlwaysAllowPolicy object`

              Tool calls are automatically approved without user confirmation.

              - `type: "always_allow"`

            - `BetaManagedAgentsAlwaysAskPolicy object`

              Tool calls require user confirmation before execution.

              - `type: "always_ask"`

            - `BetaManagedAgentsAutoPolicy object`

              The server decides each tool call individually: it judges, from the tool, its input, and the session content so far, whether the call is safe to execute or high-risk, and evaluates it to allow when judged safe and to deny when judged high-risk. A call the server cannot reach a judgement on evaluates to ask, or for some causes to deny, for example when the organization is out of credits or has reached a spend limit.

              - `type: "auto"`

        - `BetaManagedAgentsEditToolConfig object`

          Configuration for the edit tool.

          - `type: "edit"`

          - `enabled: boolean`

          - `name: "edit"`

          - `permission_policy: BetaManagedAgentsAlwaysAllowPolicy or BetaManagedAgentsAlwaysAskPolicy or BetaManagedAgentsAutoPolicy`

            Permission policy for tool execution.

            - `BetaManagedAgentsAlwaysAllowPolicy object`

              Tool calls are automatically approved without user confirmation.

            - `BetaManagedAgentsAlwaysAskPolicy object`

              Tool calls require user confirmation before execution.

            - `BetaManagedAgentsAutoPolicy object`

              The server decides each tool call individually: it judges, from the tool, its input, and the session content so far, whether the call is safe to execute or high-risk, and evaluates it to allow when judged safe and to deny when judged high-risk. A call the server cannot reach a judgement on evaluates to ask, or for some causes to deny, for example when the organization is out of credits or has reached a spend limit.

        - `BetaManagedAgentsReadToolConfig object`

          Configuration for the read tool.

          - `type: "read"`

          - `enabled: boolean`

          - `name: "read"`

          - `permission_policy: BetaManagedAgentsAlwaysAllowPolicy or BetaManagedAgentsAlwaysAskPolicy or BetaManagedAgentsAutoPolicy`

            Permission policy for tool execution.

            - `BetaManagedAgentsAlwaysAllowPolicy object`

              Tool calls are automatically approved without user confirmation.

            - `BetaManagedAgentsAlwaysAskPolicy object`

              Tool calls require user confirmation before execution.

            - `BetaManagedAgentsAutoPolicy object`

              The server decides each tool call individually: it judges, from the tool, its input, and the session content so far, whether the call is safe to execute or high-risk, and evaluates it to allow when judged safe and to deny when judged high-risk. A call the server cannot reach a judgement on evaluates to ask, or for some causes to deny, for example when the organization is out of credits or has reached a spend limit.

        - `BetaManagedAgentsWriteToolConfig object`

          Configuration for the write tool.

          - `type: "write"`

          - `enabled: boolean`

          - `name: "write"`

          - `permission_policy: BetaManagedAgentsAlwaysAllowPolicy or BetaManagedAgentsAlwaysAskPolicy or BetaManagedAgentsAutoPolicy`

            Permission policy for tool execution.

            - `BetaManagedAgentsAlwaysAllowPolicy object`

              Tool calls are automatically approved without user confirmation.

            - `BetaManagedAgentsAlwaysAskPolicy object`

              Tool calls require user confirmation before execution.

            - `BetaManagedAgentsAutoPolicy object`

              The server decides each tool call individually: it judges, from the tool, its input, and the session content so far, whether the call is safe to execute or high-risk, and evaluates it to allow when judged safe and to deny when judged high-risk. A call the server cannot reach a judgement on evaluates to ask, or for some causes to deny, for example when the organization is out of credits or has reached a spend limit.

        - `BetaManagedAgentsGlobToolConfig object`

          Configuration for the glob tool.

          - `type: "glob"`

          - `enabled: boolean`

          - `name: "glob"`

          - `permission_policy: BetaManagedAgentsAlwaysAllowPolicy or BetaManagedAgentsAlwaysAskPolicy or BetaManagedAgentsAutoPolicy`

            Permission policy for tool execution.

            - `BetaManagedAgentsAlwaysAllowPolicy object`

              Tool calls are automatically approved without user confirmation.

            - `BetaManagedAgentsAlwaysAskPolicy object`

              Tool calls require user confirmation before execution.

            - `BetaManagedAgentsAutoPolicy object`

              The server decides each tool call individually: it judges, from the tool, its input, and the session content so far, whether the call is safe to execute or high-risk, and evaluates it to allow when judged safe and to deny when judged high-risk. A call the server cannot reach a judgement on evaluates to ask, or for some causes to deny, for example when the organization is out of credits or has reached a spend limit.

        - `BetaManagedAgentsGrepToolConfig object`

          Configuration for the grep tool.

          - `type: "grep"`

          - `enabled: boolean`

          - `name: "grep"`

          - `permission_policy: BetaManagedAgentsAlwaysAllowPolicy or BetaManagedAgentsAlwaysAskPolicy or BetaManagedAgentsAutoPolicy`

            Permission policy for tool execution.

            - `BetaManagedAgentsAlwaysAllowPolicy object`

              Tool calls are automatically approved without user confirmation.

            - `BetaManagedAgentsAlwaysAskPolicy object`

              Tool calls require user confirmation before execution.

            - `BetaManagedAgentsAutoPolicy object`

              The server decides each tool call individually: it judges, from the tool, its input, and the session content so far, whether the call is safe to execute or high-risk, and evaluates it to allow when judged safe and to deny when judged high-risk. A call the server cannot reach a judgement on evaluates to ask, or for some causes to deny, for example when the organization is out of credits or has reached a spend limit.

        - `BetaManagedAgentsWebFetchToolConfig object`

          Configuration for the web_fetch tool.

          - `type: "web_fetch"`

          - `enabled: boolean`

          - `name: "web_fetch"`

          - `permission_policy: BetaManagedAgentsAlwaysAllowPolicy or BetaManagedAgentsAlwaysAskPolicy or BetaManagedAgentsAutoPolicy`

            Permission policy for tool execution.

            - `BetaManagedAgentsAlwaysAllowPolicy object`

              Tool calls are automatically approved without user confirmation.

            - `BetaManagedAgentsAlwaysAskPolicy object`

              Tool calls require user confirmation before execution.

            - `BetaManagedAgentsAutoPolicy object`

              The server decides each tool call individually: it judges, from the tool, its input, and the session content so far, whether the call is safe to execute or high-risk, and evaluates it to allow when judged safe and to deny when judged high-risk. A call the server cannot reach a judgement on evaluates to ask, or for some causes to deny, for example when the organization is out of credits or has reached a spend limit.

          - `url_sources: BetaManagedAgentsWebFetchURLSources or null`

            Which sources contribute URLs the tool may fetch, always in the object form. Null when not set, which allows every source.

            - `client_tool_results: BetaManagedAgentsWebFetchURLSourceToolFilter or null`

              Which custom tools' results contribute URLs that may be fetched. Null when not set, which allows every custom tool's results.

              - `BetaManagedAgentsWebFetchURLSourceAll object`

                Every URL from this source may be fetched. This is the default.

                - `type: "all"`

              - `BetaManagedAgentsWebFetchURLSourceNone object`

                This source contributes no URLs that may be fetched.

                - `type: "none"`

              - `BetaManagedAgentsWebFetchURLSourceOnly object`

                Only the named tools' results contribute URLs that may be fetched.

                - `type: "only"`

                - `tools: array of BetaManagedAgentsWebFetchURLSourceToolReference`

                  The tools whose results contribute. Between 1 and 128 entries, each with a different name. An empty list is rejected; use "none" to allow no tool's results.

                  - `type: "tool_reference"`

                    Must be "tool_reference".

                  - `name: string`

                    Name of the tool. Compared exactly, so upper and lower case letters are different.

                    minLength: 1, maxLength: 128

              - `BetaManagedAgentsWebFetchURLSourceExcept object`

                Every tool's results contribute URLs that may be fetched, except the named tools' results.

                - `type: "except"`

                - `tools: array of BetaManagedAgentsWebFetchURLSourceToolReference`

                  The tools whose results do not contribute. Between 1 and 128 entries, each with a different name. An empty list is rejected; use "all" to leave out no tool's results.

                  - `type: "tool_reference"`

                    Must be "tool_reference".

                  - `name: string`

                    Name of the tool. Compared exactly, so upper and lower case letters are different.

                    minLength: 1, maxLength: 128

            - `server_tool_results: BetaManagedAgentsWebFetchURLSourceToolFilter or null`

              Which of the web_search and web_fetch tools' results contribute URLs that may be fetched. Null when not set, which allows both.

            - `user_input: BetaManagedAgentsWebFetchURLSourceUserInput or null`

              Whether URLs in the text of user messages may be fetched. Null when not set, which allows them.

              - `BetaManagedAgentsWebFetchURLSourceAll object`

                Every URL from this source may be fetched. This is the default.

              - `BetaManagedAgentsWebFetchURLSourceNone object`

                This source contributes no URLs that may be fetched.

          - `allowed_domains: optional array of string`

          - `blocked_domains: optional array of string`

          - `max_content_tokens: optional number or null`

            format: int32

        - `BetaManagedAgentsWebSearchToolConfig object`

          Configuration for the web_search tool.

          - `type: "web_search"`

          - `enabled: boolean`

          - `name: "web_search"`

          - `permission_policy: BetaManagedAgentsAlwaysAllowPolicy or BetaManagedAgentsAlwaysAskPolicy or BetaManagedAgentsAutoPolicy`

            Permission policy for tool execution.

            - `BetaManagedAgentsAlwaysAllowPolicy object`

              Tool calls are automatically approved without user confirmation.

            - `BetaManagedAgentsAlwaysAskPolicy object`

              Tool calls require user confirmation before execution.

            - `BetaManagedAgentsAutoPolicy object`

              The server decides each tool call individually: it judges, from the tool, its input, and the session content so far, whether the call is safe to execute or high-risk, and evaluates it to allow when judged safe and to deny when judged high-risk. A call the server cannot reach a judgement on evaluates to ask, or for some causes to deny, for example when the organization is out of credits or has reached a spend limit.

          - `allowed_domains: optional array of string`

          - `blocked_domains: optional array of string`

          - `user_location: optional BetaManagedAgentsUserLocation or null`

            Approximate user location for search result localization.

            - `type: "approximate"`

              Location precision. Only "approximate" is supported.

            - `city: optional string or null`

              City name.

              minLength: 1, maxLength: 255

            - `country: optional string or null`

              Two-letter ISO 3166-1 country code, uppercase.

              pattern: ^[A-Z]{2}$

            - `region: optional string or null`

              Region or state name.

              minLength: 1, maxLength: 255

            - `timezone: optional string or null`

              IANA timezone identifier, e.g. "America/Los_Angeles".

              minLength: 1, maxLength: 255

      - `default_config: BetaManagedAgentsAgentToolsetDefaultConfig`

        Resolved default configuration for agent tools.

        - `enabled: boolean`

        - `permission_policy: BetaManagedAgentsAlwaysAllowPolicy or BetaManagedAgentsAlwaysAskPolicy or BetaManagedAgentsAutoPolicy`

          Permission policy for tool execution.

          - `BetaManagedAgentsAlwaysAllowPolicy object`

            Tool calls are automatically approved without user confirmation.

          - `BetaManagedAgentsAlwaysAskPolicy object`

            Tool calls require user confirmation before execution.

          - `BetaManagedAgentsAutoPolicy object`

            The server decides each tool call individually: it judges, from the tool, its input, and the session content so far, whether the call is safe to execute or high-risk, and evaluates it to allow when judged safe and to deny when judged high-risk. A call the server cannot reach a judgement on evaluates to ask, or for some causes to deny, for example when the organization is out of credits or has reached a spend limit.

    - `BetaManagedAgentsMCPToolset object`

      - `type: "mcp_toolset"`

      - `configs: array of BetaManagedAgentsMCPToolConfig`

        - `enabled: boolean`

        - `name: string`

        - `permission_policy: BetaManagedAgentsAlwaysAllowPolicy or BetaManagedAgentsAlwaysAskPolicy or BetaManagedAgentsAutoPolicy`

          Permission policy for tool execution.

          - `BetaManagedAgentsAlwaysAllowPolicy object`

            Tool calls are automatically approved without user confirmation.

          - `BetaManagedAgentsAlwaysAskPolicy object`

            Tool calls require user confirmation before execution.

          - `BetaManagedAgentsAutoPolicy object`

            The server decides each tool call individually: it judges, from the tool, its input, and the session content so far, whether the call is safe to execute or high-risk, and evaluates it to allow when judged safe and to deny when judged high-risk. A call the server cannot reach a judgement on evaluates to ask, or for some causes to deny, for example when the organization is out of credits or has reached a spend limit.

      - `default_config: BetaManagedAgentsMCPToolsetDefaultConfig`

        Resolved default configuration for all tools from an MCP server.

        - `enabled: boolean`

        - `permission_policy: BetaManagedAgentsAlwaysAllowPolicy or BetaManagedAgentsAlwaysAskPolicy or BetaManagedAgentsAutoPolicy`

          Permission policy for tool execution.

          - `BetaManagedAgentsAlwaysAllowPolicy object`

            Tool calls are automatically approved without user confirmation.

          - `BetaManagedAgentsAlwaysAskPolicy object`

            Tool calls require user confirmation before execution.

          - `BetaManagedAgentsAutoPolicy object`

            The server decides each tool call individually: it judges, from the tool, its input, and the session content so far, whether the call is safe to execute or high-risk, and evaluates it to allow when judged safe and to deny when judged high-risk. A call the server cannot reach a judgement on evaluates to ask, or for some causes to deny, for example when the organization is out of credits or has reached a spend limit.

      - `mcp_server_name: string`

    - `BetaManagedAgentsCustomTool object`

      A custom tool as returned in API responses.

      - `type: "custom"`

      - `description: string`

      - `input_schema: BetaManagedAgentsCustomToolInputSchema`

        JSON Schema for custom tool input parameters.

        - `type: "object"`

        - `properties: optional map[unknown] or null`

        - `required: optional array of string or null`

      - `name: string`

      - `permission_policy: optional BetaManagedAgentsAlwaysAllowPolicy or BetaManagedAgentsAlwaysAskPolicy or BetaManagedAgentsAutoPolicy`

        Permission policy for this tool. Can be absent when none was set, which means always_allow.

        - `BetaManagedAgentsAlwaysAllowPolicy object`

          Tool calls are automatically approved without user confirmation.

        - `BetaManagedAgentsAlwaysAskPolicy object`

          Tool calls require user confirmation before execution.

        - `BetaManagedAgentsAutoPolicy object`

          The server decides each tool call individually: it judges, from the tool, its input, and the session content so far, whether the call is safe to execute or high-risk, and evaluates it to allow when judged safe and to deny when judged high-risk. A call the server cannot reach a judgement on evaluates to ask, or for some causes to deny, for example when the organization is out of credits or has reached a spend limit.

    - `BetaManagedAgentsMemoryToolset20261030 object`

      The memory toolset of an agent, with every default filled in.

      - `type: "memory_toolset_20261030"`

      - `configs: array of BetaManagedAgentsMemoryToolConfig`

        The entries the request sent, in its order. Empty if it sent none.

        - `type: BetaManagedAgentsMemoryToolName`

          The same value as `name`.

          - `"memory_list"`

          - `"memory_read"`

          - `"memory_search"`

          - `"memory_write"`

          - `"memory_str_replace"`

          - `"memory_append"`

          - `"memory_delete"`

        - `enabled: boolean`

        - `name: BetaManagedAgentsMemoryToolName`

          Memory tool identifier. `memory_list`, `memory_read` and `memory_search` read. `memory_write`, `memory_str_replace`, `memory_append` and `memory_delete` write.

        - `permission_policy: BetaManagedAgentsAlwaysAllowPolicy or BetaManagedAgentsAlwaysAskPolicy or BetaManagedAgentsAutoPolicy`

          Permission policy for tool execution.

          - `BetaManagedAgentsAlwaysAllowPolicy object`

            Tool calls are automatically approved without user confirmation.

          - `BetaManagedAgentsAlwaysAskPolicy object`

            Tool calls require user confirmation before execution.

          - `BetaManagedAgentsAutoPolicy object`

            The server decides each tool call individually: it judges, from the tool, its input, and the session content so far, whether the call is safe to execute or high-risk, and evaluates it to allow when judged safe and to deny when judged high-risk. A call the server cannot reach a judgement on evaluates to ask, or for some causes to deny, for example when the organization is out of credits or has reached a spend limit.

      - `default_config: BetaManagedAgentsAgentToolsetDefaultConfig`

        Resolved default configuration for agent tools.

  - `updated_at: string`

    When this version was written.

    format: date-time

  - `version: number`

    The agent's current version. Starts at 1 and increments when an update changes the agent.

    format: int32

  - `execution_identity: optional BetaManagedAgentsBedrockExecutionIdentity or null`

    The IAM role that a session of this agent can take when its create-session request names no role (see the text of `execution_identity` on create session), as an object: `{"type": "aws_role", "role_arn": "<role ARN>"}`. This field does not limit the roles of the agent's sessions: a create-session request can name another role. It is not the execution role of the session's sandbox. This field is null only for an agent that was stored with no role, which no request can create.

    - `BetaManagedAgentsAWSRoleExecutionIdentity object`

      An AWS IAM role principal as returned in API responses.

      - `type: "aws_role"`

      - `role_arn: string`

        The IAM role's ARN.

## Example

```bash
curl https://bedrock.$AWS_REGION.amazonaws.com/anthropic/v1/agents \
    -H 'Content-Type: application/json' \
    -H 'anthropic-version: 2026-10-21' \
    -H 'anthropic-beta: managed-agents-2026-04-01' \
    --aws-sigv4 "aws:amz:$AWS_REGION:bedrock" \
    --user "$AWS_ACCESS_KEY_ID:$AWS_SECRET_ACCESS_KEY" \
    -H "x-amz-security-token: $AWS_SESSION_TOKEN" \
    -d '{
          "execution_identity": {
            "role_arn": "arn:aws:iam::111122223333:role/ExampleAgentRole",
            "type": "aws_role"
          },
          "model": "us.anthropic.claude-sonnet-5-5",
          "name": "My First Agent",
          "description": "A general-purpose starter agent.",
          "metadata": {
            "foo": "bar"
          },
          "skills": [
            {
              "path": "/workspace/skills",
              "type": "sandbox_path"
            }
          ],
          "system": "You are a general-purpose agent that can research, write code, run commands, and use connected tools to complete the user'\''s task end to end.",
          "tools": [
            {
              "type": "agent_toolset_20260401"
            }
          ]
        }'
```

### Response (200)

```json
{
  "id": "agent_011CZkYpogX7uDKUyvBTophP",
  "archived_at": null,
  "created_at": "2026-03-15T10:00:00Z",
  "created_by": {
    "arn": "arn:aws:iam::111122223333:role/ExampleRole",
    "role_id": "AROAEXAMPLEID",
    "type": "role_actor"
  },
  "description": "A general-purpose starter agent.",
  "mcp_servers": [
    {
      "gateway_arn": "arn:aws:bedrock-agentcore:us-east-1:111122223333:gateway/example-gateway-a1b2c3d4e5",
      "name": "example-mcp",
      "type": "aws_agentcore_gateway"
    }
  ],
  "metadata": {
    "foo": "bar"
  },
  "model": {
    "id": "us.anthropic.claude-sonnet-5-5",
    "effort": {
      "type": "low"
    },
    "inference_geo": "inference_geo",
    "speed": "standard"
  },
  "multiagent": null,
  "name": "My First Agent",
  "resource_arn": null,
  "skills": [
    {
      "path": "/workspace/skills",
      "type": "sandbox_path"
    }
  ],
  "system": "You are a general-purpose agent that can research, write code, run commands, and use connected tools to complete the user's task end to end.",
  "tools": [
    {
      "configs": [],
      "default_config": {
        "enabled": true,
        "permission_policy": {
          "type": "always_ask"
        }
      },
      "type": "agent_toolset_20260401"
    },
    {
      "configs": [],
      "default_config": {
        "enabled": true,
        "permission_policy": {
          "type": "always_ask"
        }
      },
      "mcp_server_name": "example-mcp",
      "type": "mcp_toolset"
    }
  ],
  "type": "agent",
  "updated_at": "2026-03-15T10:00:00Z",
  "version": 1,
  "execution_identity": {
    "role_arn": "arn:aws:iam::111122223333:role/ExampleAgentRole",
    "type": "aws_role"
  }
}
```