---
title: Create Agent
url: https://platform.claude.com/docs/en/api/beta/agents/create
---

# Create Agent

See the [Amazon Bedrock version](/docs/en/api/http/beta/bedrock/agents/create.md) of this page.

**POST** `/v1/agents`

Create Agent

## Headers

- `"anthropic-version": optional string`

  The version of the Claude API you want to use.

  Read more about versioning and our version history [here](https://platform.claude.com/docs/en/api/versioning?sdk=http).

- `"anthropic-beta": optional array of AnthropicBeta`

  This endpoint is in beta: requests must send `managed-agents-2026-04-01` in this header.

  - `string`

  - `"computer-use-2024-10-22"`

  - `"computer-use-2025-01-24"`

  - `"output-128k-2025-02-19"`

  - `"mcp-client-2025-04-04"`

  - `"mcp-client-2025-11-20"`

  - `"dev-full-thinking-2025-05-14"`

  - `"interleaved-thinking-2025-05-14"`

  - `"code-execution-2025-05-22"`

  - `"context-1m-2025-08-07"`

  - `"context-management-2025-06-27"`

  - `"model-context-window-exceeded-2025-08-26"`

  - `"fast-mode-2026-02-01"`

  - `"output-300k-2026-03-24"`

  - `"user-profiles-2026-03-24"`

  - `"user-profiles-2026-08-18"`

  - `"user-profiles-2026-09-04"`

  - `"advisor-tool-2026-03-01"`

  - `"managed-agents-2026-04-01"`

  - `"dreaming-2026-04-21"`

  - `"thinking-token-count-2026-05-13"`

  - `"server-side-fallback-2026-06-01"`

  - `"server-side-fallback-2026-07-01"`

  - `"fallback-credit-2026-06-01"`

  - `"fallback-credit-2026-07-01"`

  - `"agent-memory-2026-07-22"`

  - `"mid-conversation-tool-changes-2026-07-01"`

  - `"compact-2026-01-12"`

  - `"computer-use-2025-11-24"`

  - `"mcp-tunnels-2026-06-22"`

  - `"structured-outputs-2025-11-13"`

  - `"task-budgets-2026-03-13"`

  - `"thinking-display-updates-2026-08-18"`

  - `"mid-conversation-output-config-2026-07-01"`

  - `"thinking-binding-controls-2026-08-01"`

  - `"mid-conversation-system-clear-at-2026-08-21"`

  - `"compact-2026-09-04"`

  - `"inline-tools-2026-09-15"`

  - `"mcp-client-2026-09-15"`

  - `"ce-plugins-2026-09-01"`

  - `"spend-limit-reads-2026-09-26"`

  - `"telemetry-destinations-2026-08-11"`

  - `"webhooks-2026-10-07"`

  - `"admin-user-sign-out-2026-10-08"`

  - `"message-threads-2026-08-12"`

  - `"analytics-usage-cost-2026-08-24"`

  - `"experimental-claude-tag-2026-10-21"`

  - `"admin-ip-allowlist-2026-10-22"`

  - `"ce-claude-code-managed-settings-2026-10-06"`

  - `"ce-connectors-2026-09-16"`

  - `"ce-project-tags-2026-10-09"`

  - `"efs-2026-10-01"`

  - `"google-managed-data-controls-2026-09-01"`

  - `"mcp-client-2026-11-21"`

  - `"platform-efs-attestation-2026-11-05"`

  - `"resumption-2026-10-08"`

  - `"thinking-display-titles-2026-12-01"`

  - `"user-profiles-billing-2026-10-01"`

- `"anthropic-workspace-id": optional string`

  Optional header to select the Workspace for this request. The value is a Workspace ID (for example, `wrkspc_011CZkZaBF1tNoB5wlCeusgy`).

  Only needed for credentials that can act on more than one Workspace. A credential that belongs to a specific Workspace may omit it; if sent, it must match that Workspace.

## Body parameters

- `model: BetaManagedAgentsModel or BetaManagedAgentsModelConfigParams`

  Model identifier. Accepts the [model string](https://platform.claude.com/docs/en/about-claude/models/overview?sdk=http#latest-models-comparison), e.g. `claude-opus-5-5`, or a `model_config` object for additional configuration control

  - `BetaManagedAgentsModel = "claude-opus-5-6" or "claude-sonnet-5-6" or "claude-fable-5-2" or 15 more or string`

    The model that will power your agent.

    See [models](https://docs.anthropic.com/en/docs/models-overview) for additional details and options.

    - `"claude-opus-5-6"`

      Powerful intelligence for coding, knowledge work, and long-running agents

    - `"claude-sonnet-5-6"`

      Efficient model for coding and agents

    - `"claude-fable-5-2"`

      Built for the most ambitious work in coding, enterprise workflows, and the sciences

    - `"claude-haiku-5-5"`

      Fastest model for high-volume, real-time tasks

    - `"claude-sonnet-5-5"`

      Efficient model for coding and agents

    - `"claude-opus-5-5"`

      Powerful intelligence for coding, knowledge work, and long-running agents

    - `"claude-fable-5-1"`

      Frontier intelligence for ambitious tasks across coding, scientific discovery, and enterprise workflows

    - `"claude-sonnet-5"`

      Efficient model for coding and agents

    - `"claude-fable-5"`

      Next generation of intelligence for the hardest knowledge work and coding problems

    - `"claude-opus-5"`

      Powerful intelligence for long-running agents and coding

    - `"claude-opus-4-8"`

      Powerful intelligence for long-running agents and coding

    - `"claude-opus-4-7"`

      Powerful intelligence for long-running agents and coding

    - `"claude-opus-4-6"`

      Powerful intelligence for long-running agents and coding

    - `"claude-sonnet-4-6"`

      Best combination of speed and intelligence

    - `"claude-haiku-4-5"`

    - `"claude-haiku-4-5-20251001"`

    - `"claude-opus-4-5"`

      **Deprecated**: Will reach end-of-life on January 22, 2027. Please migrate to claude-opus-5-5. Visit https://docs.anthropic.com/en/docs/resources/model-deprecations for more information.

      Powerful intelligence for long-running agents and coding

    - `"claude-opus-4-5-20251101"`

      **Deprecated**: Will reach end-of-life on January 22, 2027. Please migrate to claude-opus-5-5. Visit https://docs.anthropic.com/en/docs/resources/model-deprecations for more information.

      Powerful intelligence for long-running agents and coding

    - `string`

  - `BetaManagedAgentsModelConfigParams object`

    An object that defines additional configuration control over model use

    - `id: BetaManagedAgentsModel`

      The model that will power your agent.

      See [models](https://docs.anthropic.com/en/docs/models-overview) for additional details and options.

    - `effort: optional "low" or "medium" or "high" or 2 more or BetaManagedAgentsEffortLow or BetaManagedAgentsEffortMedium or 3 more or null`

      How hard Claude works on each inference call. Accepts a bare level string (`"high"`) or `{"type": "high"}`. On create, omitting it resolves the per-model default; on update, omitting it leaves the stored value unchanged.

      - `"low"`

        Low effort. Favors latency over reasoning depth.

      - `"medium"`

        Medium effort. Balances latency and reasoning depth.

      - `"high"`

        High effort. Favors reasoning depth.

      - `"xhigh"`

        Extra-high effort. Not all models accept this level.

      - `"max"`

        Maximum effort. Favors reasoning depth over latency.

      - `BetaManagedAgentsEffortLow object`

        Low effort. Favors latency over reasoning depth.

        - `type: "low"`

      - `BetaManagedAgentsEffortMedium object`

        Medium effort. Balances latency and reasoning depth.

        - `type: "medium"`

      - `BetaManagedAgentsEffortHigh object`

        High effort. Favors reasoning depth.

        - `type: "high"`

      - `BetaManagedAgentsEffortXHigh object`

        Extra-high effort. Not all models accept this level.

        - `type: "xhigh"`

      - `BetaManagedAgentsEffortMax object`

        Maximum effort. Favors reasoning depth over latency.

        - `type: "max"`

    - `inference_geo: optional string or null`

      Geographic region for model inference. When unset, requests fall through to the workspace's default_inference_geo. On update, `model` is whole-object replacement — omitting inference_geo clears it.

    - `speed: optional "standard" or "fast" or null`

      Inference speed mode. `fast` provides significantly faster output token generation at premium pricing. Defaults to `standard`. Not all models support `fast`; invalid combinations are rejected at create time.

      - `"standard"`

      - `"fast"`

- `name: string`

  Human-readable name for the agent.

  minLength: 1, maxLength: 256

- `description: optional string or null`

  Description of what the agent does.

  maxLength: 2048

- `execution_identity: optional BetaManagedAgentsExecutionIdentityParams or null`

  Execution principal for runs of this agent. Omitting it, sending null, or sending `{"type": "service_account"}` stores the default.

  - `BetaManagedAgentsAWSRoleExecutionIdentityParams object`

    An AWS IAM role principal.

    - `type: "aws_role"`

    - `role_arn: string`

      The IAM role's ARN, e.g. "arn:aws:iam::123456789012:role/my-agent-runner". Maximum 2048 characters.

      maxLength: 2048, pattern: ^arn:aws(-[a-z]+)*:iam::[0-9]{12}:role/[\w+=,.@/-]+$

  - `BetaManagedAgentsServiceAccountExecutionIdentityParams object`

    The Anthropic-managed service account — the default execution principal. Carries no identifier.

    - `type: "service_account"`

- `mcp_servers: optional array of BetaManagedAgentsURLMCPServerParams`

  MCP servers this agent connects to. Maximum 20. Names must be unique within the array. Every server must be referenced by an `mcp_toolset` in `tools`; unreferenced servers are rejected. See the [MCP connector guide](https://platform.claude.com/docs/en/managed-agents/mcp-connector?sdk=http).

  - `type: "url"`

  - `name: string`

    Unique name for this server, referenced by mcp_toolset configurations. 1-255 characters.

    minLength: 1, maxLength: 255

  - `url: string`

    Endpoint URL for the MCP server.

    maxLength: 2048

- `metadata: optional map[string]`

  Arbitrary key-value metadata. Maximum 16 pairs, keys up to 64 chars, values up to 512 chars.

- `multiagent: optional BetaManagedAgentsMultiagentParams or null`

  Multiagent orchestration configuration.

  - `BetaManagedAgentsMultiagentCoordinatorParams object`

    Recommendation: use `multiagent_20261001` instead of `coordinator`. A coordinator topology: the session's primary thread orchestrates work by spawning session threads, each running an agent drawn from the `agents` roster.

    - `type: "coordinator"`

    - `agents: array of BetaManagedAgentsMultiagentRosterEntryParams`

      Agents the coordinator may spawn as session threads. 1–20 entries. Each entry is an agent ID string, a versioned `{"type":"agent","id","version"}` reference, or `{"type":"self"}` to allow recursive self-invocation. Entries must reference distinct agents (after resolving `self` and string forms); at most one `self`. Referenced agents must exist, must not be archived, and must not themselves have `multiagent` set (depth limit 1).

      - `string`

      - `BetaManagedAgentsAgentParams object`

        Specification for an Agent. Provide a specific `version` or use the short-form `agent="agent_id"` for the most recent version

        - `type: "agent"`

        - `id: string`

          The `agent` ID.

          minLength: 1, maxLength: 128

        - `version: optional number`

          The specific `agent` version to use. Omit to use the latest version. Must be at least 1 if specified.

          format: int32

      - `BetaManagedAgentsMultiagentSelfParams object`

        Sentinel roster entry meaning "the agent that owns this configuration". Resolved server-side to a concrete agent reference.

        - `type: "self"`

      - `BetaManagedAgentsAdvisorParams object`

        Platform advisor roster entry: a model the session's primary thread may consult mid-turn. At most one per roster; the entry occupies the roster name `anthropic.advisor`.

        - `type: "advisor"`

        - `model: string`

          A Claude model id. The model must be permitted as an advisor for this agent's model.

          minLength: 1, maxLength: 256

  - `BetaManagedAgentsMultiagent20261001Params object`

    Multiagent configuration with three members, each enabled or disabled on its own. On an update, if the agent's stored `multiagent` also has type `multiagent_20261001`, this configuration is merged into the stored one, level by level, instead of replacing it. A key that the update omits keeps its stored value. A key sent as null takes its default, on create as well, so `"workflows": null` enables workflows. An object sent with a `type` other than the stored one replaces the stored object, and the keys that it omits take their defaults. A `predefined_agents` list that is sent replaces the stored list. Every object that is sent needs its `type`, and an enabled `advisor` needs its `model`. Other validation applies to the merged result.

    - `type: "multiagent_20261001"`

    - `advisor: optional BetaManagedAgentsMultiagentAdvisorParams or null`

      Whether the session's primary thread can consult an advisor model. Defaults to disabled.

      - `BetaManagedAgentsMultiagentAdvisorEnabledParams object`

        The session's primary thread can consult `model` mid-turn.

        - `type: "enabled"`

        - `model: string`

          A Claude model id. The model must be permitted as an advisor for this agent's model.

          minLength: 1, maxLength: 256

      - `BetaManagedAgentsMultiagentAdvisorDisabledParams object`

        The agent has no advisor.

        - `type: "disabled"`

    - `subagents: optional BetaManagedAgentsMultiagentSubagentsParams or null`

      Whether the agent can spawn session threads. Defaults to enabled.

      - `BetaManagedAgentsMultiagentSubagentsEnabledParams object`

        The agent can spawn session threads. Each thread runs a predefined agent, which is a saved agent in `predefined_agents`, or an inline agent, which the agent defines when it spawns the thread and which is not saved. If `inline_agents` is disabled, `predefined_agents` must name at least one agent.

        - `type: "enabled"`

        - `inline_agents: optional BetaManagedAgentsMultiagentInlineAgentsParams or null`

          Whether the agent can define inline agents when it spawns session threads. Defaults to enabled.

          - `BetaManagedAgentsMultiagentInlineAgentsEnabledParams object`

            The agent can define inline agents.

            - `type: "enabled"`

          - `BetaManagedAgentsMultiagentInlineAgentsDisabledParams object`

            The agent cannot define inline agents.

            - `type: "disabled"`

        - `predefined_agents: optional array of BetaManagedAgentsMultiagentPredefinedAgentParams or null`

          Predefined agents that this agent can spawn as session threads. At most 20. Defaults to null. Null and an empty list both mean no predefined agents. This list is separate from `workflows.predefined_agents`, and an agent in one list is not added to the other.

          - `string`

          - `BetaManagedAgentsAgentParams object`

            Specification for an Agent. Provide a specific `version` or use the short-form `agent="agent_id"` for the most recent version

          - `BetaManagedAgentsMultiagentSelfParams object`

            Sentinel roster entry meaning "the agent that owns this configuration". Resolved server-side to a concrete agent reference.

      - `BetaManagedAgentsMultiagentSubagentsDisabledParams object`

        The agent cannot spawn session threads.

        - `type: "disabled"`

    - `workflows: optional BetaManagedAgentsMultiagentWorkflowsParams or null`

      Whether the agent can start workflow runs. Defaults to enabled.

      - `BetaManagedAgentsMultiagentWorkflowsEnabledParams object`

        The agent can start workflow runs. Each run follows a plan, a program that the agent writes. A plan can use predefined agents, which are the saved agents in `predefined_agents`, and inline agents, which it defines itself and which are not saved. If `inline_agents` is disabled, `predefined_agents` must name at least one agent.

        - `type: "enabled"`

        - `inline_agents: optional BetaManagedAgentsMultiagentInlineAgentsParams or null`

          Whether a run's plan can define inline agents. Defaults to enabled.

        - `predefined_agents: optional array of BetaManagedAgentsMultiagentPredefinedAgentParams or null`

          Predefined agents that a run's plan can use. At most 20. Defaults to null. Null and an empty list both mean no predefined agents. This list is separate from `subagents.predefined_agents`, and an agent in one list is not added to the other.

          - `string`

          - `BetaManagedAgentsAgentParams object`

            Specification for an Agent. Provide a specific `version` or use the short-form `agent="agent_id"` for the most recent version

          - `BetaManagedAgentsMultiagentSelfParams object`

            Sentinel roster entry meaning "the agent that owns this configuration". Resolved server-side to a concrete agent reference.

      - `BetaManagedAgentsMultiagentWorkflowsDisabledParams object`

        The agent cannot start workflow runs.

        - `type: "disabled"`

- `skills: optional array of BetaManagedAgentsSkillParams`

  Skills available to the agent.

  - `BetaManagedAgentsAnthropicSkillParams object`

    An Anthropic-managed skill.

    - `type: "anthropic"`

    - `skill_id: string`

      Identifier of the Anthropic skill (e.g., "xlsx").

      minLength: 1, maxLength: 64

    - `version: optional string or null`

      Version to pin. Defaults to latest if omitted.

      minLength: 1, maxLength: 64

  - `BetaManagedAgentsCustomSkillParams object`

    A user-created custom skill.

    - `type: "custom"`

    - `skill_id: string`

      Tagged ID of the custom skill (e.g., "skill_01XJ5...").

      minLength: 1, maxLength: 64

    - `version: optional string or null`

      Version to pin. Defaults to latest if omitted.

      minLength: 1, maxLength: 64

- `system: optional string or null`

  System prompt for the agent. Up to 400,000 bytes of UTF-8 text.

- `tools: optional array of BetaManagedAgentsAgentToolset20260401Params or BetaManagedAgentsMCPToolsetParams or BetaManagedAgentsCustomToolParams`

  Tool configurations available to the agent. Maximum of 256 tools across all toolsets allowed.

  - `BetaManagedAgentsAgentToolset20260401Params object`

    Configuration for built-in agent tools. Use this to enable or disable groups of tools available to the agent.

    - `type: "agent_toolset_20260401"`

    - `configs: optional array of BetaManagedAgentsAgentToolConfigParams`

      Per-tool configuration overrides.

      - `BetaManagedAgentsBashToolConfigParams object`

        Configuration override for the bash tool.

        - `type: optional "bash"`

        - `name: "bash"`

          Must be "bash".

        - `enabled: optional boolean or null`

          Whether this tool is enabled and available to Claude. Overrides the default_config setting.

        - `permission_policy: optional BetaManagedAgentsAlwaysAllowPolicy or BetaManagedAgentsAlwaysAskPolicy or BetaManagedAgentsAutoPolicy or null`

          Permission policy for this tool. Controls whether tool calls are auto-approved or require confirmation.

          - `BetaManagedAgentsAlwaysAllowPolicy object`

            Tool calls are automatically approved without user confirmation.

            - `type: "always_allow"`

          - `BetaManagedAgentsAlwaysAskPolicy object`

            Tool calls require user confirmation before execution.

            - `type: "always_ask"`

          - `BetaManagedAgentsAutoPolicy object`

            The server decides each tool call individually: it judges, from the tool, its input, and the session content so far, whether the call is safe to execute or high-risk, and evaluates it to allow when judged safe and to deny when judged high-risk. A call the server cannot reach a judgement on evaluates to ask, or for some causes to deny, for example when the organization is out of credits or has reached a spend limit.

            - `type: "auto"`

      - `BetaManagedAgentsEditToolConfigParams object`

        Configuration override for the edit tool.

        - `type: optional "edit"`

        - `name: "edit"`

          Must be "edit".

        - `enabled: optional boolean or null`

          Whether this tool is enabled and available to Claude. Overrides the default_config setting.

        - `permission_policy: optional BetaManagedAgentsAlwaysAllowPolicy or BetaManagedAgentsAlwaysAskPolicy or BetaManagedAgentsAutoPolicy or null`

          Permission policy for this tool. Controls whether tool calls are auto-approved or require confirmation.

          - `BetaManagedAgentsAlwaysAllowPolicy object`

            Tool calls are automatically approved without user confirmation.

          - `BetaManagedAgentsAlwaysAskPolicy object`

            Tool calls require user confirmation before execution.

          - `BetaManagedAgentsAutoPolicy object`

            The server decides each tool call individually: it judges, from the tool, its input, and the session content so far, whether the call is safe to execute or high-risk, and evaluates it to allow when judged safe and to deny when judged high-risk. A call the server cannot reach a judgement on evaluates to ask, or for some causes to deny, for example when the organization is out of credits or has reached a spend limit.

      - `BetaManagedAgentsReadToolConfigParams object`

        Configuration override for the read tool.

        - `type: optional "read"`

        - `name: "read"`

          Must be "read".

        - `enabled: optional boolean or null`

          Whether this tool is enabled and available to Claude. Overrides the default_config setting.

        - `permission_policy: optional BetaManagedAgentsAlwaysAllowPolicy or BetaManagedAgentsAlwaysAskPolicy or BetaManagedAgentsAutoPolicy or null`

          Permission policy for this tool. Controls whether tool calls are auto-approved or require confirmation.

          - `BetaManagedAgentsAlwaysAllowPolicy object`

            Tool calls are automatically approved without user confirmation.

          - `BetaManagedAgentsAlwaysAskPolicy object`

            Tool calls require user confirmation before execution.

          - `BetaManagedAgentsAutoPolicy object`

            The server decides each tool call individually: it judges, from the tool, its input, and the session content so far, whether the call is safe to execute or high-risk, and evaluates it to allow when judged safe and to deny when judged high-risk. A call the server cannot reach a judgement on evaluates to ask, or for some causes to deny, for example when the organization is out of credits or has reached a spend limit.

      - `BetaManagedAgentsWriteToolConfigParams object`

        Configuration override for the write tool.

        - `type: optional "write"`

        - `name: "write"`

          Must be "write".

        - `enabled: optional boolean or null`

          Whether this tool is enabled and available to Claude. Overrides the default_config setting.

        - `permission_policy: optional BetaManagedAgentsAlwaysAllowPolicy or BetaManagedAgentsAlwaysAskPolicy or BetaManagedAgentsAutoPolicy or null`

          Permission policy for this tool. Controls whether tool calls are auto-approved or require confirmation.

          - `BetaManagedAgentsAlwaysAllowPolicy object`

            Tool calls are automatically approved without user confirmation.

          - `BetaManagedAgentsAlwaysAskPolicy object`

            Tool calls require user confirmation before execution.

          - `BetaManagedAgentsAutoPolicy object`

            The server decides each tool call individually: it judges, from the tool, its input, and the session content so far, whether the call is safe to execute or high-risk, and evaluates it to allow when judged safe and to deny when judged high-risk. A call the server cannot reach a judgement on evaluates to ask, or for some causes to deny, for example when the organization is out of credits or has reached a spend limit.

      - `BetaManagedAgentsGlobToolConfigParams object`

        Configuration override for the glob tool.

        - `type: optional "glob"`

        - `name: "glob"`

          Must be "glob".

        - `enabled: optional boolean or null`

          Whether this tool is enabled and available to Claude. Overrides the default_config setting.

        - `permission_policy: optional BetaManagedAgentsAlwaysAllowPolicy or BetaManagedAgentsAlwaysAskPolicy or BetaManagedAgentsAutoPolicy or null`

          Permission policy for this tool. Controls whether tool calls are auto-approved or require confirmation.

          - `BetaManagedAgentsAlwaysAllowPolicy object`

            Tool calls are automatically approved without user confirmation.

          - `BetaManagedAgentsAlwaysAskPolicy object`

            Tool calls require user confirmation before execution.

          - `BetaManagedAgentsAutoPolicy object`

            The server decides each tool call individually: it judges, from the tool, its input, and the session content so far, whether the call is safe to execute or high-risk, and evaluates it to allow when judged safe and to deny when judged high-risk. A call the server cannot reach a judgement on evaluates to ask, or for some causes to deny, for example when the organization is out of credits or has reached a spend limit.

      - `BetaManagedAgentsGrepToolConfigParams object`

        Configuration override for the grep tool.

        - `type: optional "grep"`

        - `name: "grep"`

          Must be "grep".

        - `enabled: optional boolean or null`

          Whether this tool is enabled and available to Claude. Overrides the default_config setting.

        - `permission_policy: optional BetaManagedAgentsAlwaysAllowPolicy or BetaManagedAgentsAlwaysAskPolicy or BetaManagedAgentsAutoPolicy or null`

          Permission policy for this tool. Controls whether tool calls are auto-approved or require confirmation.

          - `BetaManagedAgentsAlwaysAllowPolicy object`

            Tool calls are automatically approved without user confirmation.

          - `BetaManagedAgentsAlwaysAskPolicy object`

            Tool calls require user confirmation before execution.

          - `BetaManagedAgentsAutoPolicy object`

            The server decides each tool call individually: it judges, from the tool, its input, and the session content so far, whether the call is safe to execute or high-risk, and evaluates it to allow when judged safe and to deny when judged high-risk. A call the server cannot reach a judgement on evaluates to ask, or for some causes to deny, for example when the organization is out of credits or has reached a spend limit.

      - `BetaManagedAgentsWebFetchToolConfigParams object`

        Configuration override for the web_fetch tool.

        - `type: optional "web_fetch"`

        - `name: "web_fetch"`

          Must be "web_fetch".

        - `allowed_domains: optional array of string`

          Only fetch URLs whose host is one of these domains or a subdomain of one. Each entry is a plain hostname like "docs.example.com" (no scheme, port, or path). At most 64 entries; an empty list is rejected (omit the field instead). Cannot be combined with blocked_domains.

        - `blocked_domains: optional array of string`

          Never fetch URLs whose host is one of these domains or a subdomain of one. Each entry is a plain hostname like "ads.example.com" (no scheme, port, or path). At most 64 entries; an empty list is rejected (omit the field instead). Cannot be combined with allowed_domains.

        - `enabled: optional boolean or null`

          Whether this tool is enabled and available to Claude. Overrides the default_config setting.

        - `max_content_tokens: optional number or null`

          Maximum number of tokens of fetched text content to include in context per call. Does not apply to binary content such as PDFs.

          format: int32

        - `permission_policy: optional BetaManagedAgentsAlwaysAllowPolicy or BetaManagedAgentsAlwaysAskPolicy or BetaManagedAgentsAutoPolicy or null`

          Permission policy for this tool. Controls whether tool calls are auto-approved or require confirmation.

          - `BetaManagedAgentsAlwaysAllowPolicy object`

            Tool calls are automatically approved without user confirmation.

          - `BetaManagedAgentsAlwaysAskPolicy object`

            Tool calls require user confirmation before execution.

          - `BetaManagedAgentsAutoPolicy object`

            The server decides each tool call individually: it judges, from the tool, its input, and the session content so far, whether the call is safe to execute or high-risk, and evaluates it to allow when judged safe and to deny when judged high-risk. A call the server cannot reach a judgement on evaluates to ask, or for some causes to deny, for example when the organization is out of credits or has reached a spend limit.

        - `url_sources: optional BetaManagedAgentsWebFetchURLSourcesParams or null`

          Which sources contribute URLs the tool may fetch. Omit to allow every source.

          - `client_tool_results: optional BetaManagedAgentsWebFetchURLSourceToolFilterParams or null`

            Which custom tools' results contribute URLs that may be fetched: "all" (the default), "none", or an only or except list. Each name in a list must be a custom tool in the same tools array.

            - `BetaManagedAgentsWebFetchURLSourceShorthand = "all" or "none"`

              String form of a url_sources value that has no field other than its type: "all" means {"type": "all"} and "none" means {"type": "none"}.

              - `"all"`

              - `"none"`

            - `BetaManagedAgentsWebFetchURLSourceToolFilter = BetaManagedAgentsWebFetchURLSourceAll or BetaManagedAgentsWebFetchURLSourceNone or BetaManagedAgentsWebFetchURLSourceOnly or BetaManagedAgentsWebFetchURLSourceExcept`

              Which tools' results contribute URLs that may be fetched.

              - `BetaManagedAgentsWebFetchURLSourceAll object`

                Every URL from this source may be fetched. This is the default.

                - `type: "all"`

              - `BetaManagedAgentsWebFetchURLSourceNone object`

                This source contributes no URLs that may be fetched.

                - `type: "none"`

              - `BetaManagedAgentsWebFetchURLSourceOnly object`

                Only the named tools' results contribute URLs that may be fetched.

                - `type: "only"`

                - `tools: array of BetaManagedAgentsWebFetchURLSourceToolReference`

                  The tools whose results contribute. Between 1 and 128 entries, each with a different name. An empty list is rejected; use "none" to allow no tool's results.

                  - `type: "tool_reference"`

                    Must be "tool_reference".

                  - `name: string`

                    Name of the tool. Compared exactly, so upper and lower case letters are different.

                    minLength: 1, maxLength: 128

              - `BetaManagedAgentsWebFetchURLSourceExcept object`

                Every tool's results contribute URLs that may be fetched, except the named tools' results.

                - `type: "except"`

                - `tools: array of BetaManagedAgentsWebFetchURLSourceToolReference`

                  The tools whose results do not contribute. Between 1 and 128 entries, each with a different name. An empty list is rejected; use "all" to leave out no tool's results.

                  - `type: "tool_reference"`

                    Must be "tool_reference".

                  - `name: string`

                    Name of the tool. Compared exactly, so upper and lower case letters are different.

                    minLength: 1, maxLength: 128

          - `server_tool_results: optional BetaManagedAgentsWebFetchURLSourceToolFilterParams or null`

            Which of the web_search and web_fetch tools' results contribute URLs that may be fetched: "all" (the default), "none", or an only or except list. Each name in a list must be "web_search" or "web_fetch".

          - `user_input: optional BetaManagedAgentsWebFetchURLSourceUserInputParams or null`

            Whether URLs in the text of user messages may be fetched: "all" (the default) or "none".

            - `BetaManagedAgentsWebFetchURLSourceShorthand = "all" or "none"`

              String form of a url_sources value that has no field other than its type: "all" means {"type": "all"} and "none" means {"type": "none"}.

            - `BetaManagedAgentsWebFetchURLSourceUserInput = BetaManagedAgentsWebFetchURLSourceAll or BetaManagedAgentsWebFetchURLSourceNone`

              Whether URLs in the text of user messages may be fetched.

              - `BetaManagedAgentsWebFetchURLSourceAll object`

                Every URL from this source may be fetched. This is the default.

              - `BetaManagedAgentsWebFetchURLSourceNone object`

                This source contributes no URLs that may be fetched.

      - `BetaManagedAgentsWebSearchToolConfigParams object`

        Configuration override for the web_search tool.

        - `type: optional "web_search"`

        - `name: "web_search"`

          Must be "web_search".

        - `allowed_domains: optional array of string`

          Only return search results whose host is one of these domains or a subdomain of one. Each entry is a plain hostname like "docs.example.com" (no scheme or port; an optional path suffix is accepted). At most 64 entries; an empty list is rejected (omit the field instead). Cannot be combined with blocked_domains.

        - `blocked_domains: optional array of string`

          Never return search results whose host is one of these domains or a subdomain of one. Each entry is a plain hostname like "ads.example.com" (no scheme or port; an optional path suffix is accepted). At most 64 entries; an empty list is rejected (omit the field instead). Cannot be combined with allowed_domains.

        - `enabled: optional boolean or null`

          Whether this tool is enabled and available to Claude. Overrides the default_config setting.

        - `permission_policy: optional BetaManagedAgentsAlwaysAllowPolicy or BetaManagedAgentsAlwaysAskPolicy or BetaManagedAgentsAutoPolicy or null`

          Permission policy for this tool. Controls whether tool calls are auto-approved or require confirmation.

          - `BetaManagedAgentsAlwaysAllowPolicy object`

            Tool calls are automatically approved without user confirmation.

          - `BetaManagedAgentsAlwaysAskPolicy object`

            Tool calls require user confirmation before execution.

          - `BetaManagedAgentsAutoPolicy object`

            The server decides each tool call individually: it judges, from the tool, its input, and the session content so far, whether the call is safe to execute or high-risk, and evaluates it to allow when judged safe and to deny when judged high-risk. A call the server cannot reach a judgement on evaluates to ask, or for some causes to deny, for example when the organization is out of credits or has reached a spend limit.

        - `user_location: optional BetaManagedAgentsUserLocation or null`

          Approximate user location for search result localization.

          - `type: "approximate"`

            Location precision. Only "approximate" is supported.

          - `city: optional string or null`

            City name.

            minLength: 1, maxLength: 255

          - `country: optional string or null`

            Two-letter ISO 3166-1 country code, uppercase.

            pattern: ^[A-Z]{2}$

          - `region: optional string or null`

            Region or state name.

            minLength: 1, maxLength: 255

          - `timezone: optional string or null`

            IANA timezone identifier, e.g. "America/Los_Angeles".

            minLength: 1, maxLength: 255

    - `default_config: optional BetaManagedAgentsAgentToolsetDefaultConfigParams or null`

      Default configuration applied to all tools in this set.

      - `enabled: optional boolean or null`

        Whether tools are enabled and available to Claude by default. Defaults to true if not specified.

      - `permission_policy: optional BetaManagedAgentsAlwaysAllowPolicy or BetaManagedAgentsAlwaysAskPolicy or BetaManagedAgentsAutoPolicy or null`

        Default permission policy for tools. Controls whether tool calls are auto-approved or require confirmation.

        - `BetaManagedAgentsAlwaysAllowPolicy object`

          Tool calls are automatically approved without user confirmation.

        - `BetaManagedAgentsAlwaysAskPolicy object`

          Tool calls require user confirmation before execution.

        - `BetaManagedAgentsAutoPolicy object`

          The server decides each tool call individually: it judges, from the tool, its input, and the session content so far, whether the call is safe to execute or high-risk, and evaluates it to allow when judged safe and to deny when judged high-risk. A call the server cannot reach a judgement on evaluates to ask, or for some causes to deny, for example when the organization is out of credits or has reached a spend limit.

  - `BetaManagedAgentsMCPToolsetParams object`

    Configuration for tools from an MCP server defined in `mcp_servers`.

    - `type: "mcp_toolset"`

    - `mcp_server_name: string`

      Name of the MCP server. Must match a server name from the mcp_servers array. 1-255 characters.

      minLength: 1, maxLength: 255

    - `configs: optional array of BetaManagedAgentsMCPToolConfigParams`

      Per-tool configuration overrides.

      - `name: string`

        Name of the MCP tool to configure. 1-128 characters.

        minLength: 1, maxLength: 128

      - `enabled: optional boolean or null`

        Whether this tool is enabled. Overrides the `default_config` setting.

      - `permission_policy: optional BetaManagedAgentsAlwaysAllowPolicy or BetaManagedAgentsAlwaysAskPolicy or BetaManagedAgentsAutoPolicy or null`

        Permission policy for this tool. Overrides the `default_config` setting.

        - `BetaManagedAgentsAlwaysAllowPolicy object`

          Tool calls are automatically approved without user confirmation.

        - `BetaManagedAgentsAlwaysAskPolicy object`

          Tool calls require user confirmation before execution.

        - `BetaManagedAgentsAutoPolicy object`

          The server decides each tool call individually: it judges, from the tool, its input, and the session content so far, whether the call is safe to execute or high-risk, and evaluates it to allow when judged safe and to deny when judged high-risk. A call the server cannot reach a judgement on evaluates to ask, or for some causes to deny, for example when the organization is out of credits or has reached a spend limit.

    - `default_config: optional BetaManagedAgentsMCPToolsetDefaultConfigParams or null`

      Default configuration for all tools from this server.

      - `enabled: optional boolean or null`

        Whether tools are enabled by default. Defaults to true if not specified.

      - `permission_policy: optional BetaManagedAgentsAlwaysAllowPolicy or BetaManagedAgentsAlwaysAskPolicy or BetaManagedAgentsAutoPolicy or null`

        Default permission policy for tools from this server.

        - `BetaManagedAgentsAlwaysAllowPolicy object`

          Tool calls are automatically approved without user confirmation.

        - `BetaManagedAgentsAlwaysAskPolicy object`

          Tool calls require user confirmation before execution.

        - `BetaManagedAgentsAutoPolicy object`

          The server decides each tool call individually: it judges, from the tool, its input, and the session content so far, whether the call is safe to execute or high-risk, and evaluates it to allow when judged safe and to deny when judged high-risk. A call the server cannot reach a judgement on evaluates to ask, or for some causes to deny, for example when the organization is out of credits or has reached a spend limit.

  - `BetaManagedAgentsCustomToolParams object`

    A custom tool that the API client runs rather than the agent. Calls reach the client as `agent.custom_tool_use` events, and each event says what the client does next. The tool's `permission_policy` sets how the server decides each call: it allows the call (`always_allow`), asks for a `user.tool_confirmation` first (`always_ask`), or judges each call and can allow it, ask or refuse it (`auto`).

    - `type: "custom"`

    - `description: string`

      Description of what the tool does, shown to the agent to help it decide when to use the tool.

      minLength: 1

    - `input_schema: BetaManagedAgentsCustomToolInputSchema`

      JSON Schema defining the expected input parameters for the tool.

      - `type: "object"`

      - `properties: optional map[unknown] or null`

      - `required: optional array of string or null`

    - `name: string`

      Unique name for the tool. 1-128 characters; letters, digits, underscores, and hyphens.

      minLength: 1, maxLength: 128, pattern: ^[a-zA-Z0-9_-]{1,128}$

    - `permission_policy: optional BetaManagedAgentsAlwaysAllowPolicy or BetaManagedAgentsAlwaysAskPolicy or BetaManagedAgentsAutoPolicy or null`

      Permission policy for this tool, evaluated by the server for each call. The decision is in `evaluated_permission` on the call's `agent.custom_tool_use` event. On allow the client runs the tool and sends `user.custom_tool_result`. On ask the client first answers with `user.tool_confirmation` naming the event id and, if it allowed the call, runs the tool and sends `user.custom_tool_result` for the same id. On deny the client does not run the tool: the server closes the call with an error result itself, any result the client sends for that id has no effect, and the agent continues. Defaults to always_allow.

      - `BetaManagedAgentsAlwaysAllowPolicy object`

        Tool calls are automatically approved without user confirmation.

      - `BetaManagedAgentsAlwaysAskPolicy object`

        Tool calls require user confirmation before execution.

      - `BetaManagedAgentsAutoPolicy object`

        The server decides each tool call individually: it judges, from the tool, its input, and the session content so far, whether the call is safe to execute or high-risk, and evaluates it to allow when judged safe and to deny when judged high-risk. A call the server cannot reach a judgement on evaluates to ask, or for some causes to deny, for example when the organization is out of credits or has reached a spend limit.

## Returns

- `BetaManagedAgentsAgent object`

  A Managed Agents `agent`.

  - `type: "agent"`

  - `id: string`

  - `archived_at: string or null`

    When the agent was archived. Null if not archived.

    format: date-time

  - `created_at: string`

    A timestamp in RFC 3339 format

    format: date-time

  - `description: string or null`

  - `execution_identity: BetaManagedAgentsExecutionIdentity`

    Execution principal for runs of this agent. Always present; `{"type": "service_account"}` when runs carry no customer-named principal.

    - `BetaManagedAgentsAWSRoleExecutionIdentity object`

      An AWS IAM role principal as returned in API responses.

      - `type: "aws_role"`

      - `role_arn: string`

        The IAM role's ARN.

    - `BetaManagedAgentsServiceAccountExecutionIdentity object`

      The Anthropic-managed service account as returned in API responses.

      - `type: "service_account"`

  - `mcp_servers: array of BetaManagedAgentsMCPServerURLDefinition`

    - `type: "url"`

    - `name: string`

    - `url: string`

  - `metadata: map[string]`

  - `model: BetaManagedAgentsModelConfig`

    Model identifier and configuration.

    - `id: BetaManagedAgentsModel`

      The model that will power your agent.

      See [models](https://docs.anthropic.com/en/docs/models-overview) for additional details and options.

      - `"claude-opus-5-6"`

        Powerful intelligence for coding, knowledge work, and long-running agents

      - `"claude-sonnet-5-6"`

        Efficient model for coding and agents

      - `"claude-fable-5-2"`

        Built for the most ambitious work in coding, enterprise workflows, and the sciences

      - `"claude-haiku-5-5"`

        Fastest model for high-volume, real-time tasks

      - `"claude-sonnet-5-5"`

        Efficient model for coding and agents

      - `"claude-opus-5-5"`

        Powerful intelligence for coding, knowledge work, and long-running agents

      - `"claude-fable-5-1"`

        Frontier intelligence for ambitious tasks across coding, scientific discovery, and enterprise workflows

      - `"claude-sonnet-5"`

        Efficient model for coding and agents

      - `"claude-fable-5"`

        Next generation of intelligence for the hardest knowledge work and coding problems

      - `"claude-opus-5"`

        Powerful intelligence for long-running agents and coding

      - `"claude-opus-4-8"`

        Powerful intelligence for long-running agents and coding

      - `"claude-opus-4-7"`

        Powerful intelligence for long-running agents and coding

      - `"claude-opus-4-6"`

        Powerful intelligence for long-running agents and coding

      - `"claude-sonnet-4-6"`

        Best combination of speed and intelligence

      - `"claude-haiku-4-5"`

      - `"claude-haiku-4-5-20251001"`

      - `"claude-opus-4-5"`

        **Deprecated**: Will reach end-of-life on January 22, 2027. Please migrate to claude-opus-5-5. Visit https://docs.anthropic.com/en/docs/resources/model-deprecations for more information.

        Powerful intelligence for long-running agents and coding

      - `"claude-opus-4-5-20251101"`

        **Deprecated**: Will reach end-of-life on January 22, 2027. Please migrate to claude-opus-5-5. Visit https://docs.anthropic.com/en/docs/resources/model-deprecations for more information.

        Powerful intelligence for long-running agents and coding

      - `string`

    - `effort: optional BetaManagedAgentsEffortLow or BetaManagedAgentsEffortMedium or BetaManagedAgentsEffortHigh or 2 more`

      How hard Claude works on each inference call. One of `low`, `medium`, `high`, `xhigh`, `max`. Always present; resolved to the per-model default at save time when not supplied.

      - `BetaManagedAgentsEffortLow object`

        Low effort. Favors latency over reasoning depth.

        - `type: "low"`

      - `BetaManagedAgentsEffortMedium object`

        Medium effort. Balances latency and reasoning depth.

        - `type: "medium"`

      - `BetaManagedAgentsEffortHigh object`

        High effort. Favors reasoning depth.

        - `type: "high"`

      - `BetaManagedAgentsEffortXHigh object`

        Extra-high effort. Not all models accept this level.

        - `type: "xhigh"`

      - `BetaManagedAgentsEffortMax object`

        Maximum effort. Favors reasoning depth over latency.

        - `type: "max"`

    - `inference_geo: optional string`

      Geographic region for model inference. When unset, requests fall through to the workspace's default_inference_geo.

    - `speed: optional "standard" or "fast"`

      Inference speed mode. `fast` provides significantly faster output token generation at premium pricing. Defaults to `standard`. Not all models support `fast`; invalid combinations are rejected at create time.

      - `"standard"`

      - `"fast"`

  - `multiagent: BetaManagedAgentsMultiagent or null`

    Multiagent orchestration configuration. Null when the agent is single-threaded.

    - `BetaManagedAgentsMultiagentCoordinator object`

      Resolved coordinator topology with a concrete agent roster.

      - `type: "coordinator"`

      - `agents: array of BetaManagedAgentsAgentReference or BetaManagedAgentsAdvisor`

        Agents the coordinator may spawn as session threads, each resolved to a specific version.

        - `BetaManagedAgentsAgentReference object`

          A resolved agent reference with a concrete version.

          - `type: "agent"`

          - `id: string`

          - `version: number`

            format: int32

        - `BetaManagedAgentsAdvisor object`

          Platform advisor roster entry: a model the session's primary thread may consult mid-turn.

          - `type: "advisor"`

          - `model: string`

            The advisor model id.

    - `BetaManagedAgentsMultiagent20261001 object`

      Resolved multiagent configuration with three members, each enabled or disabled on its own.

      - `type: "multiagent_20261001"`

      - `advisor: BetaManagedAgentsMultiagentAdvisor`

        Whether the session's primary thread can consult an advisor model.

        - `BetaManagedAgentsMultiagentAdvisorEnabled object`

          The session's primary thread can consult `model` mid-turn.

          - `type: "enabled"`

          - `model: string`

            The advisor model id.

        - `BetaManagedAgentsMultiagentAdvisorDisabled object`

          The agent has no advisor.

          - `type: "disabled"`

      - `subagents: BetaManagedAgentsMultiagentSubagents`

        Whether the agent can spawn session threads.

        - `BetaManagedAgentsMultiagentSubagentsEnabled object`

          The agent can spawn session threads.

          - `type: "enabled"`

          - `inline_agents: BetaManagedAgentsMultiagentInlineAgents`

            Whether the agent can define inline agents, which are not saved, when it spawns session threads.

            - `BetaManagedAgentsMultiagentInlineAgentsEnabled object`

              The agent can define inline agents.

              - `type: "enabled"`

            - `BetaManagedAgentsMultiagentInlineAgentsDisabled object`

              The agent cannot define inline agents.

              - `type: "disabled"`

          - `predefined_agents: array of BetaManagedAgentsAgentReference`

            Predefined agents, which are saved agents that this agent can spawn as session threads, each resolved to a specific version.

            - `type: "agent"`

            - `id: string`

            - `version: number`

              format: int32

        - `BetaManagedAgentsMultiagentSubagentsDisabled object`

          The agent cannot spawn session threads.

          - `type: "disabled"`

      - `workflows: BetaManagedAgentsMultiagentWorkflows`

        Whether the agent can start workflow runs.

        - `BetaManagedAgentsMultiagentWorkflowsEnabled object`

          The agent can start workflow runs.

          - `type: "enabled"`

          - `inline_agents: BetaManagedAgentsMultiagentInlineAgents`

            Whether a run's plan can define inline agents, which are not saved.

          - `predefined_agents: array of BetaManagedAgentsAgentReference`

            Predefined agents, which are saved agents that a run's plan can use, each resolved to a specific version.

            - `type: "agent"`

            - `id: string`

            - `version: number`

              format: int32

        - `BetaManagedAgentsMultiagentWorkflowsDisabled object`

          The agent cannot start workflow runs.

          - `type: "disabled"`

  - `name: string`

  - `skills: array of BetaManagedAgentsAnthropicSkill or BetaManagedAgentsCustomSkill`

    - `BetaManagedAgentsAnthropicSkill object`

      A resolved Anthropic-managed skill.

      - `type: "anthropic"`

      - `skill_id: string`

      - `version: string`

    - `BetaManagedAgentsCustomSkill object`

      A resolved user-created custom skill.

      - `type: "custom"`

      - `skill_id: string`

      - `version: string`

  - `system: string or null`

  - `tools: array of BetaManagedAgentsAgentToolset20260401 or BetaManagedAgentsMCPToolset or BetaManagedAgentsCustomTool`

    - `BetaManagedAgentsAgentToolset20260401 object`

      - `type: "agent_toolset_20260401"`

      - `configs: array of BetaManagedAgentsAgentToolConfig`

        - `BetaManagedAgentsBashToolConfig object`

          Configuration for the bash tool.

          - `type: "bash"`

          - `enabled: boolean`

          - `name: "bash"`

          - `permission_policy: BetaManagedAgentsAlwaysAllowPolicy or BetaManagedAgentsAlwaysAskPolicy or BetaManagedAgentsAutoPolicy`

            Permission policy for tool execution.

            - `BetaManagedAgentsAlwaysAllowPolicy object`

              Tool calls are automatically approved without user confirmation.

              - `type: "always_allow"`

            - `BetaManagedAgentsAlwaysAskPolicy object`

              Tool calls require user confirmation before execution.

              - `type: "always_ask"`

            - `BetaManagedAgentsAutoPolicy object`

              The server decides each tool call individually: it judges, from the tool, its input, and the session content so far, whether the call is safe to execute or high-risk, and evaluates it to allow when judged safe and to deny when judged high-risk. A call the server cannot reach a judgement on evaluates to ask, or for some causes to deny, for example when the organization is out of credits or has reached a spend limit.

              - `type: "auto"`

        - `BetaManagedAgentsEditToolConfig object`

          Configuration for the edit tool.

          - `type: "edit"`

          - `enabled: boolean`

          - `name: "edit"`

          - `permission_policy: BetaManagedAgentsAlwaysAllowPolicy or BetaManagedAgentsAlwaysAskPolicy or BetaManagedAgentsAutoPolicy`

            Permission policy for tool execution.

            - `BetaManagedAgentsAlwaysAllowPolicy object`

              Tool calls are automatically approved without user confirmation.

            - `BetaManagedAgentsAlwaysAskPolicy object`

              Tool calls require user confirmation before execution.

            - `BetaManagedAgentsAutoPolicy object`

              The server decides each tool call individually: it judges, from the tool, its input, and the session content so far, whether the call is safe to execute or high-risk, and evaluates it to allow when judged safe and to deny when judged high-risk. A call the server cannot reach a judgement on evaluates to ask, or for some causes to deny, for example when the organization is out of credits or has reached a spend limit.

        - `BetaManagedAgentsReadToolConfig object`

          Configuration for the read tool.

          - `type: "read"`

          - `enabled: boolean`

          - `name: "read"`

          - `permission_policy: BetaManagedAgentsAlwaysAllowPolicy or BetaManagedAgentsAlwaysAskPolicy or BetaManagedAgentsAutoPolicy`

            Permission policy for tool execution.

            - `BetaManagedAgentsAlwaysAllowPolicy object`

              Tool calls are automatically approved without user confirmation.

            - `BetaManagedAgentsAlwaysAskPolicy object`

              Tool calls require user confirmation before execution.

            - `BetaManagedAgentsAutoPolicy object`

              The server decides each tool call individually: it judges, from the tool, its input, and the session content so far, whether the call is safe to execute or high-risk, and evaluates it to allow when judged safe and to deny when judged high-risk. A call the server cannot reach a judgement on evaluates to ask, or for some causes to deny, for example when the organization is out of credits or has reached a spend limit.

        - `BetaManagedAgentsWriteToolConfig object`

          Configuration for the write tool.

          - `type: "write"`

          - `enabled: boolean`

          - `name: "write"`

          - `permission_policy: BetaManagedAgentsAlwaysAllowPolicy or BetaManagedAgentsAlwaysAskPolicy or BetaManagedAgentsAutoPolicy`

            Permission policy for tool execution.

            - `BetaManagedAgentsAlwaysAllowPolicy object`

              Tool calls are automatically approved without user confirmation.

            - `BetaManagedAgentsAlwaysAskPolicy object`

              Tool calls require user confirmation before execution.

            - `BetaManagedAgentsAutoPolicy object`

              The server decides each tool call individually: it judges, from the tool, its input, and the session content so far, whether the call is safe to execute or high-risk, and evaluates it to allow when judged safe and to deny when judged high-risk. A call the server cannot reach a judgement on evaluates to ask, or for some causes to deny, for example when the organization is out of credits or has reached a spend limit.

        - `BetaManagedAgentsGlobToolConfig object`

          Configuration for the glob tool.

          - `type: "glob"`

          - `enabled: boolean`

          - `name: "glob"`

          - `permission_policy: BetaManagedAgentsAlwaysAllowPolicy or BetaManagedAgentsAlwaysAskPolicy or BetaManagedAgentsAutoPolicy`

            Permission policy for tool execution.

            - `BetaManagedAgentsAlwaysAllowPolicy object`

              Tool calls are automatically approved without user confirmation.

            - `BetaManagedAgentsAlwaysAskPolicy object`

              Tool calls require user confirmation before execution.

            - `BetaManagedAgentsAutoPolicy object`

              The server decides each tool call individually: it judges, from the tool, its input, and the session content so far, whether the call is safe to execute or high-risk, and evaluates it to allow when judged safe and to deny when judged high-risk. A call the server cannot reach a judgement on evaluates to ask, or for some causes to deny, for example when the organization is out of credits or has reached a spend limit.

        - `BetaManagedAgentsGrepToolConfig object`

          Configuration for the grep tool.

          - `type: "grep"`

          - `enabled: boolean`

          - `name: "grep"`

          - `permission_policy: BetaManagedAgentsAlwaysAllowPolicy or BetaManagedAgentsAlwaysAskPolicy or BetaManagedAgentsAutoPolicy`

            Permission policy for tool execution.

            - `BetaManagedAgentsAlwaysAllowPolicy object`

              Tool calls are automatically approved without user confirmation.

            - `BetaManagedAgentsAlwaysAskPolicy object`

              Tool calls require user confirmation before execution.

            - `BetaManagedAgentsAutoPolicy object`

              The server decides each tool call individually: it judges, from the tool, its input, and the session content so far, whether the call is safe to execute or high-risk, and evaluates it to allow when judged safe and to deny when judged high-risk. A call the server cannot reach a judgement on evaluates to ask, or for some causes to deny, for example when the organization is out of credits or has reached a spend limit.

        - `BetaManagedAgentsWebFetchToolConfig object`

          Configuration for the web_fetch tool.

          - `type: "web_fetch"`

          - `enabled: boolean`

          - `name: "web_fetch"`

          - `permission_policy: BetaManagedAgentsAlwaysAllowPolicy or BetaManagedAgentsAlwaysAskPolicy or BetaManagedAgentsAutoPolicy`

            Permission policy for tool execution.

            - `BetaManagedAgentsAlwaysAllowPolicy object`

              Tool calls are automatically approved without user confirmation.

            - `BetaManagedAgentsAlwaysAskPolicy object`

              Tool calls require user confirmation before execution.

            - `BetaManagedAgentsAutoPolicy object`

              The server decides each tool call individually: it judges, from the tool, its input, and the session content so far, whether the call is safe to execute or high-risk, and evaluates it to allow when judged safe and to deny when judged high-risk. A call the server cannot reach a judgement on evaluates to ask, or for some causes to deny, for example when the organization is out of credits or has reached a spend limit.

          - `url_sources: BetaManagedAgentsWebFetchURLSources or null`

            Which sources contribute URLs the tool may fetch, always in the object form. Null when not set, which allows every source.

            - `client_tool_results: BetaManagedAgentsWebFetchURLSourceToolFilter or null`

              Which custom tools' results contribute URLs that may be fetched. Null when not set, which allows every custom tool's results.

              - `BetaManagedAgentsWebFetchURLSourceAll object`

                Every URL from this source may be fetched. This is the default.

                - `type: "all"`

              - `BetaManagedAgentsWebFetchURLSourceNone object`

                This source contributes no URLs that may be fetched.

                - `type: "none"`

              - `BetaManagedAgentsWebFetchURLSourceOnly object`

                Only the named tools' results contribute URLs that may be fetched.

                - `type: "only"`

                - `tools: array of BetaManagedAgentsWebFetchURLSourceToolReference`

                  The tools whose results contribute. Between 1 and 128 entries, each with a different name. An empty list is rejected; use "none" to allow no tool's results.

                  - `type: "tool_reference"`

                    Must be "tool_reference".

                  - `name: string`

                    Name of the tool. Compared exactly, so upper and lower case letters are different.

                    minLength: 1, maxLength: 128

              - `BetaManagedAgentsWebFetchURLSourceExcept object`

                Every tool's results contribute URLs that may be fetched, except the named tools' results.

                - `type: "except"`

                - `tools: array of BetaManagedAgentsWebFetchURLSourceToolReference`

                  The tools whose results do not contribute. Between 1 and 128 entries, each with a different name. An empty list is rejected; use "all" to leave out no tool's results.

                  - `type: "tool_reference"`

                    Must be "tool_reference".

                  - `name: string`

                    Name of the tool. Compared exactly, so upper and lower case letters are different.

                    minLength: 1, maxLength: 128

            - `server_tool_results: BetaManagedAgentsWebFetchURLSourceToolFilter or null`

              Which of the web_search and web_fetch tools' results contribute URLs that may be fetched. Null when not set, which allows both.

            - `user_input: BetaManagedAgentsWebFetchURLSourceUserInput or null`

              Whether URLs in the text of user messages may be fetched. Null when not set, which allows them.

              - `BetaManagedAgentsWebFetchURLSourceAll object`

                Every URL from this source may be fetched. This is the default.

              - `BetaManagedAgentsWebFetchURLSourceNone object`

                This source contributes no URLs that may be fetched.

          - `allowed_domains: optional array of string`

          - `blocked_domains: optional array of string`

          - `max_content_tokens: optional number or null`

            format: int32

        - `BetaManagedAgentsWebSearchToolConfig object`

          Configuration for the web_search tool.

          - `type: "web_search"`

          - `enabled: boolean`

          - `name: "web_search"`

          - `permission_policy: BetaManagedAgentsAlwaysAllowPolicy or BetaManagedAgentsAlwaysAskPolicy or BetaManagedAgentsAutoPolicy`

            Permission policy for tool execution.

            - `BetaManagedAgentsAlwaysAllowPolicy object`

              Tool calls are automatically approved without user confirmation.

            - `BetaManagedAgentsAlwaysAskPolicy object`

              Tool calls require user confirmation before execution.

            - `BetaManagedAgentsAutoPolicy object`

              The server decides each tool call individually: it judges, from the tool, its input, and the session content so far, whether the call is safe to execute or high-risk, and evaluates it to allow when judged safe and to deny when judged high-risk. A call the server cannot reach a judgement on evaluates to ask, or for some causes to deny, for example when the organization is out of credits or has reached a spend limit.

          - `allowed_domains: optional array of string`

          - `blocked_domains: optional array of string`

          - `user_location: optional BetaManagedAgentsUserLocation or null`

            Approximate user location for search result localization.

            - `type: "approximate"`

              Location precision. Only "approximate" is supported.

            - `city: optional string or null`

              City name.

              minLength: 1, maxLength: 255

            - `country: optional string or null`

              Two-letter ISO 3166-1 country code, uppercase.

              pattern: ^[A-Z]{2}$

            - `region: optional string or null`

              Region or state name.

              minLength: 1, maxLength: 255

            - `timezone: optional string or null`

              IANA timezone identifier, e.g. "America/Los_Angeles".

              minLength: 1, maxLength: 255

      - `default_config: BetaManagedAgentsAgentToolsetDefaultConfig`

        Resolved default configuration for agent tools.

        - `enabled: boolean`

        - `permission_policy: BetaManagedAgentsAlwaysAllowPolicy or BetaManagedAgentsAlwaysAskPolicy or BetaManagedAgentsAutoPolicy`

          Permission policy for tool execution.

          - `BetaManagedAgentsAlwaysAllowPolicy object`

            Tool calls are automatically approved without user confirmation.

          - `BetaManagedAgentsAlwaysAskPolicy object`

            Tool calls require user confirmation before execution.

          - `BetaManagedAgentsAutoPolicy object`

            The server decides each tool call individually: it judges, from the tool, its input, and the session content so far, whether the call is safe to execute or high-risk, and evaluates it to allow when judged safe and to deny when judged high-risk. A call the server cannot reach a judgement on evaluates to ask, or for some causes to deny, for example when the organization is out of credits or has reached a spend limit.

    - `BetaManagedAgentsMCPToolset object`

      - `type: "mcp_toolset"`

      - `configs: array of BetaManagedAgentsMCPToolConfig`

        - `enabled: boolean`

        - `name: string`

        - `permission_policy: BetaManagedAgentsAlwaysAllowPolicy or BetaManagedAgentsAlwaysAskPolicy or BetaManagedAgentsAutoPolicy`

          Permission policy for tool execution.

          - `BetaManagedAgentsAlwaysAllowPolicy object`

            Tool calls are automatically approved without user confirmation.

          - `BetaManagedAgentsAlwaysAskPolicy object`

            Tool calls require user confirmation before execution.

          - `BetaManagedAgentsAutoPolicy object`

            The server decides each tool call individually: it judges, from the tool, its input, and the session content so far, whether the call is safe to execute or high-risk, and evaluates it to allow when judged safe and to deny when judged high-risk. A call the server cannot reach a judgement on evaluates to ask, or for some causes to deny, for example when the organization is out of credits or has reached a spend limit.

      - `default_config: BetaManagedAgentsMCPToolsetDefaultConfig`

        Resolved default configuration for all tools from an MCP server.

        - `enabled: boolean`

        - `permission_policy: BetaManagedAgentsAlwaysAllowPolicy or BetaManagedAgentsAlwaysAskPolicy or BetaManagedAgentsAutoPolicy`

          Permission policy for tool execution.

          - `BetaManagedAgentsAlwaysAllowPolicy object`

            Tool calls are automatically approved without user confirmation.

          - `BetaManagedAgentsAlwaysAskPolicy object`

            Tool calls require user confirmation before execution.

          - `BetaManagedAgentsAutoPolicy object`

            The server decides each tool call individually: it judges, from the tool, its input, and the session content so far, whether the call is safe to execute or high-risk, and evaluates it to allow when judged safe and to deny when judged high-risk. A call the server cannot reach a judgement on evaluates to ask, or for some causes to deny, for example when the organization is out of credits or has reached a spend limit.

      - `mcp_server_name: string`

    - `BetaManagedAgentsCustomTool object`

      A custom tool as returned in API responses.

      - `type: "custom"`

      - `description: string`

      - `input_schema: BetaManagedAgentsCustomToolInputSchema`

        JSON Schema for custom tool input parameters.

        - `type: "object"`

        - `properties: optional map[unknown] or null`

        - `required: optional array of string or null`

      - `name: string`

      - `permission_policy: optional BetaManagedAgentsAlwaysAllowPolicy or BetaManagedAgentsAlwaysAskPolicy or BetaManagedAgentsAutoPolicy`

        Permission policy for this tool. Can be absent when none was set, which means always_allow.

        - `BetaManagedAgentsAlwaysAllowPolicy object`

          Tool calls are automatically approved without user confirmation.

        - `BetaManagedAgentsAlwaysAskPolicy object`

          Tool calls require user confirmation before execution.

        - `BetaManagedAgentsAutoPolicy object`

          The server decides each tool call individually: it judges, from the tool, its input, and the session content so far, whether the call is safe to execute or high-risk, and evaluates it to allow when judged safe and to deny when judged high-risk. A call the server cannot reach a judgement on evaluates to ask, or for some causes to deny, for example when the organization is out of credits or has reached a spend limit.

  - `updated_at: string`

    A timestamp in RFC 3339 format

    format: date-time

  - `version: number`

    The agent's current version. Starts at 1 and increments when the agent is modified.

    format: int32

## Example

```bash
curl https://api.anthropic.com/v1/agents \
    -H 'Content-Type: application/json' \
    -H 'anthropic-version: 2026-10-21' \
    -H 'anthropic-beta: managed-agents-2026-04-01' \
    -H "Authorization: Bearer $ANTHROPIC_API_KEY" \
    -d '{
          "model": {
            "id": "claude-opus-5-5",
            "effort": "high",
            "speed": "standard"
          },
          "name": "My First Agent",
          "description": "A general-purpose starter agent.",
          "metadata": {
            "foo": "bar"
          },
          "multiagent": {
            "type": "multiagent_20261001",
            "workflows": {
              "type": "enabled"
            }
          },
          "system": "You are a general-purpose agent that can research, write code, run commands, and use connected tools to complete the user'\''s task end to end.",
          "tools": [
            {
              "type": "agent_toolset_20260401"
            }
          ]
        }'
```

### Response (200)

```json
{
  "id": "agent_011CZkYpogX7uDKUyvBTophP",
  "archived_at": null,
  "created_at": "2026-03-15T10:00:00Z",
  "description": "A general-purpose starter agent.",
  "execution_identity": {
    "type": "service_account"
  },
  "mcp_servers": [
    {
      "name": "example-mcp",
      "type": "url",
      "url": "https://example-server.modelcontextprotocol.io/sse"
    }
  ],
  "metadata": {
    "foo": "bar"
  },
  "model": {
    "id": "claude-opus-5-5",
    "effort": {
      "type": "low"
    },
    "inference_geo": "inference_geo",
    "speed": "standard"
  },
  "multiagent": null,
  "name": "My First Agent",
  "skills": [
    {
      "skill_id": "xlsx",
      "type": "anthropic",
      "version": "1"
    },
    {
      "skill_id": "skill_011CZkZFNu9hAbo3jZPRgTmx",
      "type": "custom",
      "version": "2"
    }
  ],
  "system": "You are a general-purpose agent that can research, write code, run commands, and use connected tools to complete the user's task end to end.",
  "tools": [
    {
      "configs": [],
      "default_config": {
        "enabled": true,
        "permission_policy": {
          "type": "always_ask"
        }
      },
      "type": "agent_toolset_20260401"
    }
  ],
  "type": "agent",
  "updated_at": "2026-03-15T10:00:00Z",
  "version": 1
}
```

## Example (Claude Platform on AWS)

```bash
curl https://aws-external-anthropic.$AWS_REGION.api.aws/v1/agents \
    -H 'Content-Type: application/json' \
    -H 'anthropic-version: 2026-10-21' \
    -H 'anthropic-beta: managed-agents-2026-04-01' \
    --aws-sigv4 "aws:amz:$AWS_REGION:aws-external-anthropic" \
    --user "$AWS_ACCESS_KEY_ID:$AWS_SECRET_ACCESS_KEY" \
    -H "x-amz-security-token: $AWS_SESSION_TOKEN" \
    -H "anthropic-workspace-id: $ANTHROPIC_AWS_WORKSPACE_ID" \
    -d '{
          "model": {
            "id": "claude-opus-5-5",
            "effort": "high",
            "speed": "standard"
          },
          "name": "My First Agent",
          "description": "A general-purpose starter agent.",
          "metadata": {
            "foo": "bar"
          },
          "multiagent": {
            "type": "multiagent_20261001",
            "workflows": {
              "type": "enabled"
            }
          },
          "system": "You are a general-purpose agent that can research, write code, run commands, and use connected tools to complete the user'\''s task end to end.",
          "tools": [
            {
              "type": "agent_toolset_20260401"
            }
          ]
        }'
```

## Example (Google Cloud, Anthropic managed)

```bash
curl https://claude.googleapis.com/v1/projects/$ANTHROPIC_GOOGLE_CLOUD_PROJECT/locations/global/workspaces/$ANTHROPIC_GOOGLE_CLOUD_WORKSPACE_ID/invoke/v1/agents \
    -H 'Content-Type: application/json' \
    -H 'anthropic-version: 2026-10-21' \
    -H 'anthropic-beta: managed-agents-2026-04-01' \
    -H "Authorization: Bearer $(gcloud auth application-default print-access-token)" \
    -d '{
          "model": {
            "id": "claude-opus-5-5",
            "effort": "high",
            "speed": "standard"
          },
          "name": "My First Agent",
          "description": "A general-purpose starter agent.",
          "metadata": {
            "foo": "bar"
          },
          "multiagent": {
            "type": "multiagent_20261001",
            "workflows": {
              "type": "enabled"
            }
          },
          "system": "You are a general-purpose agent that can research, write code, run commands, and use connected tools to complete the user'\''s task end to end.",
          "tools": [
            {
              "type": "agent_toolset_20260401"
            }
          ]
        }'
```