---
title: Create Bundle
url: https://platform.claude.com/docs/en/api/beta/organization/claude_tag/bundles/create
---

# Create Bundle

**POST** `/v1/organizations/claude_tag/bundles`

Create a Bundle. The new Bundle grants nothing and is not attached to anything. Two Bundles can have the same `display_name`, so sending the request again creates a second Bundle. After a timeout or a 5xx error, wait briefly, then list the Bundles before you send the request again. The request returns 400 if the organization already has 400 or more Bundles.

## Headers

- `"anthropic-version": optional string`

  The version of the Claude API you want to use.

  Read more about versioning and our version history [here](https://platform.claude.com/docs/en/api/versioning?sdk=http).

- `"anthropic-beta": optional array of AnthropicBeta`

  This endpoint is in beta: requests must send `experimental-claude-tag-2026-10-21` in this header.

  - `string`

  - `"computer-use-2024-10-22"`

  - `"computer-use-2025-01-24"`

  - `"output-128k-2025-02-19"`

  - `"mcp-client-2025-04-04"`

  - `"mcp-client-2025-11-20"`

  - `"dev-full-thinking-2025-05-14"`

  - `"interleaved-thinking-2025-05-14"`

  - `"code-execution-2025-05-22"`

  - `"context-1m-2025-08-07"`

  - `"context-management-2025-06-27"`

  - `"model-context-window-exceeded-2025-08-26"`

  - `"fast-mode-2026-02-01"`

  - `"output-300k-2026-03-24"`

  - `"user-profiles-2026-03-24"`

  - `"user-profiles-2026-08-18"`

  - `"user-profiles-2026-09-04"`

  - `"advisor-tool-2026-03-01"`

  - `"managed-agents-2026-04-01"`

  - `"dreaming-2026-04-21"`

  - `"thinking-token-count-2026-05-13"`

  - `"server-side-fallback-2026-06-01"`

  - `"server-side-fallback-2026-07-01"`

  - `"fallback-credit-2026-06-01"`

  - `"fallback-credit-2026-07-01"`

  - `"agent-memory-2026-07-22"`

  - `"mid-conversation-tool-changes-2026-07-01"`

  - `"compact-2026-01-12"`

  - `"computer-use-2025-11-24"`

  - `"mcp-tunnels-2026-06-22"`

  - `"structured-outputs-2025-11-13"`

  - `"task-budgets-2026-03-13"`

  - `"thinking-display-updates-2026-08-18"`

  - `"mid-conversation-output-config-2026-07-01"`

  - `"thinking-binding-controls-2026-08-01"`

  - `"mid-conversation-system-clear-at-2026-08-21"`

  - `"compact-2026-09-04"`

  - `"inline-tools-2026-09-15"`

  - `"mcp-client-2026-09-15"`

  - `"ce-plugins-2026-09-01"`

  - `"spend-limit-reads-2026-09-26"`

  - `"telemetry-destinations-2026-08-11"`

  - `"webhooks-2026-10-07"`

  - `"admin-user-sign-out-2026-10-08"`

  - `"message-threads-2026-08-12"`

  - `"analytics-usage-cost-2026-08-24"`

  - `"experimental-claude-tag-2026-10-21"`

  - `"admin-ip-allowlist-2026-10-22"`

  - `"ce-claude-code-managed-settings-2026-10-06"`

  - `"ce-connectors-2026-09-16"`

  - `"ce-project-tags-2026-10-09"`

  - `"efs-2026-10-01"`

  - `"google-managed-data-controls-2026-09-01"`

  - `"mcp-client-2026-11-21"`

  - `"platform-efs-attestation-2026-11-05"`

  - `"resumption-2026-10-08"`

  - `"thinking-display-titles-2026-12-01"`

  - `"user-profiles-billing-2026-10-01"`

## Body parameters

- `display_name: string`

  The Bundle's name: a single line of up to 200 bytes (UTF-8) that is not blank. Another Bundle can have the same name.

- `description: optional string or null`

  What the Bundle is for, up to 2,000 bytes (UTF-8). Leading and trailing white space is removed. If null or blank, the Bundle has no description.

- `instructions: optional string or null`

  Instructions for Claude, up to 10,000 bytes (UTF-8), added to the instructions of every session that can use the Bundle. If null or empty, the Bundle has no instructions.

## Returns

- `BetaClaudeTagBundle object`

  A named set of access that Claude can use in a Slack channel or a Slack workspace: connectors, Plugins, repositories, credentials, and domains. You can create and edit a Bundle in claude.ai or through this API. You can change its connectors or delete the Bundle only in claude.ai.

  - `type: "bundle"`

  - `id: string`

    The Bundle's identifier. Starts with `capp_`.

  - `created_at: string`

    Time the Bundle was created.

    format: date-time

  - `description: string or null`

    What the Bundle is for. Null when it has none.

  - `display_name: string`

    The Bundle's name. Always set.

  - `instructions: string or null`

    Instructions for Claude, added to the instructions of every session that can use the Bundle. Null when it has none.

  - `updated_at: string`

    Time of the last change to the Bundle.

    format: date-time

## Errors

Any method can also return the general [HTTP errors](https://platform.claude.com/docs/en/api/errors?sdk=http).

Each code below is the value of `error.details.error_code` in the response body.

- `bundle_limit_exceeded` (HTTP status 400)

  The organization has reached the limit on Bundles.

- `cmek_not_ruled_out` (HTTP status 400)

  The request is not supported for an organization that may use customer-managed encryption keys.

- `cmek_operation_unsupported` (HTTP status 400)

  The request is not supported for an organization that uses customer-managed encryption keys.

- `api_key_scope_missing` (HTTP status 403)

  The API key lacks the scope the request needs: `read:claude_tag` for a read, `write:claude_tag` for a change.

- `claude_tag_writes_not_enabled` (HTTP status 403)

  Changes through the Claude Tag API are not enabled for the organization.

- `compliance_configuration_restricted` (HTTP status 403)

  The organization's compliance configuration does not let Claude Tag store anything new.

- `organization_level_scoped_api_key_required` (HTTP status 403)

  The credential is not a scoped API key that is bound at the organization level.

- `remote_sessions_not_enabled` (HTTP status 403)

  Remote sessions are not enabled for the organization.

## Example

```bash
curl https://api.anthropic.com/v1/organizations/claude_tag/bundles \
    -H 'Content-Type: application/json' \
    -H 'anthropic-version: 2026-10-21' \
    -H 'anthropic-beta: experimental-claude-tag-2026-10-21' \
    -H "Authorization: Bearer $ANTHROPIC_API_KEY" \
    -d '{
          "display_name": "display_name"
        }'
```

### Response (200)

```json
{
  "id": "id",
  "created_at": "2019-12-27T18:11:19.117Z",
  "description": "description",
  "display_name": "display_name",
  "instructions": "instructions",
  "type": "bundle",
  "updated_at": "2019-12-27T18:11:19.117Z"
}
```