---
title: Create Bundle Credential
url: https://platform.claude.com/docs/en/api/beta/organization/claude_tag/bundles/credentials/create
---

# Create Bundle Credential

**POST** `/v1/organizations/claude_tag/bundles/{bundle_id}/credentials`

Add a credential to a Bundle. Sessions that use the Bundle can then reach the credential's hosts and paths with any HTTP method. Claude Tag adds the credential to those requests. In an Anthropic-hosted environment, this does not apply to Claude's fetch tool or to API requests and Git operations on GitHub. The secret is not tried against the service, and no response returns it. The request can be sent again after a timeout or a 5xx: it returns 409 if the credential was stored.

## Path parameters

- `bundle_id: string`

  The Bundle's identifier, starting with `capp_`.

## Headers

- `"anthropic-version": optional string`

  The version of the Claude API you want to use.

  Read more about versioning and our version history [here](https://platform.claude.com/docs/en/api/versioning?sdk=http).

- `"anthropic-beta": optional array of AnthropicBeta`

  This endpoint is in beta: requests must send `experimental-claude-tag-2026-10-21` in this header.

  - `string`

  - `"computer-use-2024-10-22"`

  - `"computer-use-2025-01-24"`

  - `"output-128k-2025-02-19"`

  - `"mcp-client-2025-04-04"`

  - `"mcp-client-2025-11-20"`

  - `"dev-full-thinking-2025-05-14"`

  - `"interleaved-thinking-2025-05-14"`

  - `"code-execution-2025-05-22"`

  - `"context-1m-2025-08-07"`

  - `"context-management-2025-06-27"`

  - `"model-context-window-exceeded-2025-08-26"`

  - `"fast-mode-2026-02-01"`

  - `"output-300k-2026-03-24"`

  - `"user-profiles-2026-03-24"`

  - `"user-profiles-2026-08-18"`

  - `"user-profiles-2026-09-04"`

  - `"advisor-tool-2026-03-01"`

  - `"managed-agents-2026-04-01"`

  - `"dreaming-2026-04-21"`

  - `"thinking-token-count-2026-05-13"`

  - `"server-side-fallback-2026-06-01"`

  - `"server-side-fallback-2026-07-01"`

  - `"fallback-credit-2026-06-01"`

  - `"fallback-credit-2026-07-01"`

  - `"agent-memory-2026-07-22"`

  - `"mid-conversation-tool-changes-2026-07-01"`

  - `"compact-2026-01-12"`

  - `"computer-use-2025-11-24"`

  - `"mcp-tunnels-2026-06-22"`

  - `"structured-outputs-2025-11-13"`

  - `"task-budgets-2026-03-13"`

  - `"thinking-display-updates-2026-08-18"`

  - `"mid-conversation-output-config-2026-07-01"`

  - `"thinking-binding-controls-2026-08-01"`

  - `"mid-conversation-system-clear-at-2026-08-21"`

  - `"compact-2026-09-04"`

  - `"inline-tools-2026-09-15"`

  - `"mcp-client-2026-09-15"`

  - `"ce-plugins-2026-09-01"`

  - `"spend-limit-reads-2026-09-26"`

  - `"telemetry-destinations-2026-08-11"`

  - `"webhooks-2026-10-07"`

  - `"admin-user-sign-out-2026-10-08"`

  - `"message-threads-2026-08-12"`

  - `"analytics-usage-cost-2026-08-24"`

  - `"experimental-claude-tag-2026-10-21"`

  - `"admin-ip-allowlist-2026-10-22"`

  - `"ce-claude-code-managed-settings-2026-10-06"`

  - `"ce-connectors-2026-09-16"`

  - `"ce-project-tags-2026-10-09"`

  - `"efs-2026-10-01"`

  - `"google-managed-data-controls-2026-09-01"`

  - `"mcp-client-2026-11-21"`

  - `"platform-efs-attestation-2026-11-05"`

  - `"resumption-2026-10-08"`

  - `"thinking-display-titles-2026-12-01"`

  - `"user-profiles-billing-2026-10-01"`

## Body parameters

- `allowed_hosts: array of string`

  The hosts to send the credential to. 1 to 100 entries. An entry is a hostname, or `*.` followed by a domain.

- `auth: BetaClaudeTagBundleCredentialAuthParam`

  How the credential authenticates.

  - `BetaClaudeTagBundleCredentialBearerAuthParam object`

    Send fixed headers. Each replaces a header of the same name that the session sent.

    - `type: "bearer"`

    - `headers: array of BetaClaudeTagBundleCredentialHeaderParam`

      The headers to send, 1 to 16.

      - `name: string`

        An HTTP header name, up to 128 bytes.

      - `value: string`

        The header's whole value, with any scheme, as in `Bearer sk_...`. Up to 8,192 bytes. Never returned.

  - `BetaClaudeTagBundleCredentialBasicAuthParam object`

    Send a username and password by HTTP Basic authentication.

    - `type: "basic"`

    - `password: string`

      The password, up to 8,192 bytes. It can be empty. Never returned.

    - `username: string`

      The username, 1 to 512 bytes. Never returned.

  - `BetaClaudeTagBundleCredentialGCPServiceAccountKeyAuthParam object`

    Send an access token that Claude Tag gets with a Google Cloud service-account key.

    - `type: "gcp_service_account_key"`

    - `key: string`

      The JSON key file of a Google Cloud service account. Never returned.

    - `scope: string`

      One or more OAuth scopes, separated by spaces.

    - `subject: optional string or null`

      The email address of the Google Workspace user to act as. Null acts as the service account.

  - `BetaClaudeTagBundleCredentialOAuth2JWTBearerAuthParam object`

    Send an access token that Claude Tag gets with a signed JWT (RFC 7523).

    - `type: "oauth2_jwt_bearer"`

    - `audience: string`

      The JWT's `aud` claim.

    - `issuer: string`

      The JWT's `iss` claim.

    - `private_key: string`

      An unencrypted RSA private key in PEM format. Never returned.

    - `token_endpoint: string`

      The HTTPS URL that exchanges the JWT for an access token.

    - `jwt_lifetime_seconds: optional number or null`

      How many seconds each JWT is valid, 1 to 3,600. Defaults to 300.

      format: int32

    - `scope: optional string or null`

      The JWT's `scope` claim. Null sends none.

    - `subject: optional string or null`

      The JWT's `sub` claim. Null sends none.

- `display_name: string`

  A single-line name, up to 255 characters.

- `path_prefixes: optional array of string or null`

  The starts of the paths to send the credential to. Up to 8 entries of up to 128 bytes, each starting with `/`. Null or an empty list allows every path.

## Returns

- `BetaClaudeTagBundleCredential object`

  A secret a Bundle holds for an outside service. Claude Tag adds it to the requests that a session sends to that service, and does not give it to the session.

  - `type: "bundle_credential"`

  - `id: string`

    The credential's identifier. Starts with `apc_`.

  - `allowed_hosts: array of string`

    The hosts the credential is sent to. An entry is a hostname, or `*.` followed by a domain, which covers the hosts under that domain and not the domain itself. Never empty.

  - `auth: BetaClaudeTagBundleCredentialAuth`

    How the credential authenticates.

    - `BetaClaudeTagBundleCredentialBearerAuth object`

      The credential sends fixed headers.

      - `type: "bearer"`

      - `headers: array of BetaClaudeTagBundleCredentialHeader`

        The headers it sends. Their values are never returned.

        - `name: string`

          The header's name.

    - `BetaClaudeTagBundleCredentialBasicAuth object`

      The credential sends a username and password by HTTP Basic authentication. Neither is returned.

      - `type: "basic"`

    - `BetaClaudeTagBundleCredentialAnthropicOIDCAuth object`

      A credential of the type `anthropic_oidc`, which is managed in claude.ai.

      - `type: "anthropic_oidc"`

    - `BetaClaudeTagBundleCredentialAWSSigV4Auth object`

      A credential of the type `aws_sigv4`, which is managed in claude.ai.

      - `type: "aws_sigv4"`

    - `BetaClaudeTagBundleCredentialBodyParamAuth object`

      A credential of the type `body_param`, which is managed in claude.ai.

      - `type: "body_param"`

    - `BetaClaudeTagBundleCredentialGCPServiceAccountKeyAuth object`

      An access token that Claude Tag gets with a Google Cloud service-account key.

      - `type: "gcp_service_account_key"`

      - `scope: string`

        The scope of its access tokens.

      - `subject: string or null`

        The email address of the Google Workspace user it acts as. Null when it acts as the service account.

    - `BetaClaudeTagBundleCredentialMCPOAuthAuth object`

      A credential of the type `mcp_oauth`, which is managed in claude.ai.

      - `type: "mcp_oauth"`

    - `BetaClaudeTagBundleCredentialOAuth2AuthorizationCodeAuth object`

      A credential of the type `oauth2_authorization_code`, which is managed in claude.ai.

      - `type: "oauth2_authorization_code"`

    - `BetaClaudeTagBundleCredentialOAuth2ClientCredentialsAuth object`

      A credential of the type `oauth2_client_credentials`, which is managed in claude.ai.

      - `type: "oauth2_client_credentials"`

    - `BetaClaudeTagBundleCredentialOAuth2JWTBearerAuth object`

      An access token that Claude Tag gets with a signed JWT (RFC 7523).

      - `type: "oauth2_jwt_bearer"`

      - `audience: string`

        The JWT's `aud` claim.

      - `issuer: string`

        The JWT's `iss` claim.

      - `jwt_lifetime_seconds: number`

        How many seconds each JWT is valid.

        format: int32

      - `scope: string or null`

        The JWT's `scope` claim. Null when it has none.

      - `subject: string or null`

        The JWT's `sub` claim. Null when it has none.

      - `token_endpoint: string`

        The URL that exchanges the JWT for an access token.

    - `BetaClaudeTagBundleCredentialGCPIAPAuth object`

      A credential of the type `gcp_iap`, which is managed in claude.ai.

      - `type: "gcp_iap"`

  - `bundle_id: string`

    The Bundle's identifier. Starts with `capp_`.

  - `created_at: string`

    Time the credential was created.

    format: date-time

  - `display_name: string`

    The credential's name. Always set.

  - `last_used_at: string or null`

    Time the credential was last sent. Null when it never was. It can trail the last use.

    format: date-time

  - `path_prefixes: array of string or null`

    The starts of the paths the credential is sent to. Empty when every path is allowed. Null when `read_only` is true.

  - `read_only: boolean`

    True when this API cannot update or delete the credential. A person changes it in claude.ai.

  - `updated_at: string`

    Time of the last change to the credential.

    format: date-time

## Errors

Any method can also return the general [HTTP errors](https://platform.claude.com/docs/en/api/errors?sdk=http).

Each code below is the value of `error.details.error_code` in the response body.

- `bundle_attachment_not_supported` (HTTP status 400)

  The Bundle has an attachment this API does not support editing, so the Bundle can be changed only in claude.ai.

- `bundle_on_call` (HTTP status 400)

  This Bundle is managed in claude.ai and can't be changed through the API.

- `cmek_not_ruled_out` (HTTP status 400)

  The request is not supported for an organization that may use customer-managed encryption keys.

- `cmek_operation_unsupported` (HTTP status 400)

  The request is not supported for an organization that uses customer-managed encryption keys.

- `credential_auth_required` (HTTP status 400)

  The update lets the credential match a request that it did not match before, or changes a setting in `auth`, and leaves the secret out.

- `credential_host_not_allowed` (HTTP status 400)

  The request includes a host that no credential may reach.

- `credential_host_restricted` (HTTP status 400)

  The organization has a network rule that blocks requests to a host in the request or requires approval for them.

- `credential_limit_exceeded` (HTTP status 400)

  The Bundle holds as many credentials as it can. Only a create returns this.

- `api_key_scope_missing` (HTTP status 403)

  The API key lacks the scope the request needs: `read:claude_tag` for a read, `write:claude_tag` for a change.

- `claude_tag_writes_not_enabled` (HTTP status 403)

  Changes through the Claude Tag API are not enabled for the organization.

- `compliance_configuration_restricted` (HTTP status 403)

  The organization's compliance configuration does not let Claude Tag store anything new.

- `organization_level_scoped_api_key_required` (HTTP status 403)

  The credential is not a scoped API key that is bound at the organization level.

- `remote_sessions_not_enabled` (HTTP status 403)

  Remote sessions are not enabled for the organization.

- `credential_already_exists` (HTTP status 409)

  Another credential of the Bundle has the same `allowed_hosts` and `path_prefixes`.

- `credential_host_in_use` (HTTP status 409)

  `allowed_hosts` covers a host that a read-only credential of the Bundle also covers.

## Example

```bash
curl https://api.anthropic.com/v1/organizations/claude_tag/bundles/$BUNDLE_ID/credentials \
    -H 'Content-Type: application/json' \
    -H 'anthropic-version: 2026-10-21' \
    -H 'anthropic-beta: experimental-claude-tag-2026-10-21' \
    -H "Authorization: Bearer $ANTHROPIC_API_KEY" \
    -d '{
          "allowed_hosts": [
            "api.example.com"
          ],
          "auth": {
            "headers": [
              {
                "name": "Authorization",
                "value": "Bearer YOUR_TOKEN"
              }
            ],
            "type": "bearer"
          },
          "display_name": "Internal billing API"
        }'
```

### Response (200)

```json
{
  "id": "apc_01SvpyRQK3nN6eH9uhRA7n1q",
  "allowed_hosts": [
    "api.example.com"
  ],
  "auth": {
    "headers": [
      {
        "name": "Authorization"
      }
    ],
    "type": "bearer"
  },
  "bundle_id": "capp_011CZkZjLP1cWxj5EtMmdgbq",
  "created_at": "2026-12-09T18:00:00Z",
  "display_name": "Internal billing API",
  "last_used_at": null,
  "path_prefixes": [
    "/api/v1/"
  ],
  "read_only": false,
  "type": "bundle_credential",
  "updated_at": "2026-12-09T18:00:00Z"
}
```