---
title: Create Bundle Domain
url: https://platform.claude.com/docs/en/api/beta/organization/claude_tag/bundles/domains/create
---

# Create Bundle Domain

**POST** `/v1/organizations/claude_tag/bundles/{bundle_id}/domains`

Allow or block requests in the sessions that can use a Bundle. In an Anthropic-hosted environment, this does not apply to Claude's fetch tool or to API requests and Git operations on GitHub. A Bundle attached closer to the channel can override a block. Allowing a named host covers only `GET`, `HEAD`, and `OPTIONS` by default and stops other methods that only the environment allowed. The request can be sent again after a timeout or a 5xx: it returns 409 if the Bundle Domain was stored.

## Path parameters

- `bundle_id: string`

  The Bundle's identifier, starting with `capp_`.

## Headers

- `"anthropic-version": optional string`

  The version of the Claude API you want to use.

  Read more about versioning and our version history [here](https://platform.claude.com/docs/en/api/versioning?sdk=http).

- `"anthropic-beta": optional array of AnthropicBeta`

  This endpoint is in beta: requests must send `experimental-claude-tag-2026-10-21` in this header.

  - `string`

  - `"computer-use-2024-10-22"`

  - `"computer-use-2025-01-24"`

  - `"output-128k-2025-02-19"`

  - `"mcp-client-2025-04-04"`

  - `"mcp-client-2025-11-20"`

  - `"dev-full-thinking-2025-05-14"`

  - `"interleaved-thinking-2025-05-14"`

  - `"code-execution-2025-05-22"`

  - `"context-1m-2025-08-07"`

  - `"context-management-2025-06-27"`

  - `"model-context-window-exceeded-2025-08-26"`

  - `"fast-mode-2026-02-01"`

  - `"output-300k-2026-03-24"`

  - `"user-profiles-2026-03-24"`

  - `"user-profiles-2026-08-18"`

  - `"user-profiles-2026-09-04"`

  - `"advisor-tool-2026-03-01"`

  - `"managed-agents-2026-04-01"`

  - `"dreaming-2026-04-21"`

  - `"thinking-token-count-2026-05-13"`

  - `"server-side-fallback-2026-06-01"`

  - `"server-side-fallback-2026-07-01"`

  - `"fallback-credit-2026-06-01"`

  - `"fallback-credit-2026-07-01"`

  - `"agent-memory-2026-07-22"`

  - `"mid-conversation-tool-changes-2026-07-01"`

  - `"compact-2026-01-12"`

  - `"computer-use-2025-11-24"`

  - `"mcp-tunnels-2026-06-22"`

  - `"structured-outputs-2025-11-13"`

  - `"task-budgets-2026-03-13"`

  - `"thinking-display-updates-2026-08-18"`

  - `"mid-conversation-output-config-2026-07-01"`

  - `"thinking-binding-controls-2026-08-01"`

  - `"mid-conversation-system-clear-at-2026-08-21"`

  - `"compact-2026-09-04"`

  - `"inline-tools-2026-09-15"`

  - `"mcp-client-2026-09-15"`

  - `"ce-plugins-2026-09-01"`

  - `"spend-limit-reads-2026-09-26"`

  - `"telemetry-destinations-2026-08-11"`

  - `"webhooks-2026-10-07"`

  - `"admin-user-sign-out-2026-10-08"`

  - `"message-threads-2026-08-12"`

  - `"analytics-usage-cost-2026-08-24"`

  - `"experimental-claude-tag-2026-10-21"`

  - `"admin-ip-allowlist-2026-10-22"`

  - `"ce-claude-code-managed-settings-2026-10-06"`

  - `"ce-connectors-2026-09-16"`

  - `"ce-project-tags-2026-10-09"`

  - `"efs-2026-10-01"`

  - `"google-managed-data-controls-2026-09-01"`

  - `"mcp-client-2026-11-21"`

  - `"platform-efs-attestation-2026-11-05"`

  - `"resumption-2026-10-08"`

  - `"thinking-display-titles-2026-12-01"`

  - `"user-profiles-billing-2026-10-01"`

## Body parameters

- `action: BetaClaudeTagBundleDomainAction`

  What happens to those requests.

  - `BetaClaudeTagBundleDomainAllow object`

    Let the requests through.

    - `type: "allow"`

  - `BetaClaudeTagBundleDomainBlock object`

    Refuse the requests.

    - `type: "block"`

- `match: BetaClaudeTagBundleDomainMatchParam`

  The requests to cover.

  - `hosts: array of string`

    The hosts. An entry is a hostname, or `*.` followed by a domain. `*.example.com` does not cover `example.com` itself. To allow every host, send `["*"]`. You cannot use `*` in a block or with other hosts.

  - `methods: optional array of BetaClaudeTagBundleDomainMethod or null`

    The HTTP methods. Null covers every method, including `POST` and `DELETE`. Defaults to `GET`, `HEAD`, and `OPTIONS` for an allow and to every method for a block.

    - `"GET"`

    - `"HEAD"`

    - `"POST"`

    - `"PUT"`

    - `"PATCH"`

    - `"DELETE"`

    - `"OPTIONS"`

  - `path_patterns: optional array of string or null`

    RE2 regular expressions for the paths. A pattern can match anywhere in the path. Null, the default, covers every path.

  - `ports: optional array of number or null`

    The port numbers. Defaults to `[443]` for an allow, and to null, which covers every port, for a block. It cannot be null for an allow.

## Returns

- `BetaClaudeTagBundleDomain object`

  A network rule of a Bundle. It allows or blocks requests in the sessions that can use the Bundle.

  - `type: "bundle_domain"`

  - `id: string`

    The Bundle Domain's identifier. Starts with `apr_`.

  - `action: BetaClaudeTagBundleDomainAction`

    What happens to those requests.

    - `BetaClaudeTagBundleDomainAllow object`

      Let the requests through.

      - `type: "allow"`

    - `BetaClaudeTagBundleDomainBlock object`

      Refuse the requests.

      - `type: "block"`

  - `bundle_id: string`

    The Bundle's identifier. Starts with `capp_`.

  - `created_at: string`

    Time the Bundle Domain was created.

    format: date-time

  - `match: BetaClaudeTagBundleDomainMatch`

    The requests it covers.

    - `condition: string or null`

      A CEL expression that the requests also fit. Null when there is none. This API cannot set it.

    - `hosts: array of string`

      The hosts. An entry is a hostname, or `*.` followed by a domain, which covers the hosts under that domain and not the domain itself. `["*"]` covers every host. Never empty.

    - `methods: array of BetaClaudeTagBundleDomainMethod or null`

      The HTTP methods. Null for every method.

      - `"GET"`

      - `"HEAD"`

      - `"POST"`

      - `"PUT"`

      - `"PATCH"`

      - `"DELETE"`

      - `"OPTIONS"`

    - `path_patterns: array of string or null`

      RE2 regular expressions for the paths. Null for every path.

    - `ports: array of number or null`

      The ports. Null for every port.

  - `read_only: boolean`

    True when this API cannot update or delete the Bundle Domain.

  - `updated_at: string`

    Time of the last change to the Bundle Domain.

    format: date-time

## Errors

Any method can also return the general [HTTP errors](https://platform.claude.com/docs/en/api/errors?sdk=http).

Each code below is the value of `error.details.error_code` in the response body.

- `bundle_attachment_not_supported` (HTTP status 400)

  The Bundle has an attachment this API does not support editing, so the Bundle can be changed only in claude.ai.

- `bundle_on_call` (HTTP status 400)

  This Bundle is managed in claude.ai and can't be changed through the API.

- `cmek_not_ruled_out` (HTTP status 400)

  The request is not supported for an organization that may use customer-managed encryption keys.

- `cmek_operation_unsupported` (HTTP status 400)

  The request is not supported for an organization that uses customer-managed encryption keys.

- `credential_host_restricted` (HTTP status 400)

  The organization has a network rule that blocks requests to a host in the request or requires approval for them.

- `domain_limit_exceeded` (HTTP status 400)

  The Bundle holds as many Bundle Domains as it can. Only a create returns this.

- `api_key_scope_missing` (HTTP status 403)

  The API key lacks the scope the request needs: `read:claude_tag` for a read, `write:claude_tag` for a change.

- `claude_tag_writes_not_enabled` (HTTP status 403)

  Changes through the Claude Tag API are not enabled for the organization.

- `compliance_configuration_restricted` (HTTP status 403)

  The organization's compliance configuration does not let Claude Tag store anything new.

- `organization_level_scoped_api_key_required` (HTTP status 403)

  The credential is not a scoped API key that is bound at the organization level.

- `remote_sessions_not_enabled` (HTTP status 403)

  Remote sessions are not enabled for the organization.

- `domain_already_exists` (HTTP status 409)

  Another Bundle Domain of the Bundle has the same `match` and `action`.

## Example

```bash
curl https://api.anthropic.com/v1/organizations/claude_tag/bundles/$BUNDLE_ID/domains \
    -H 'Content-Type: application/json' \
    -H 'anthropic-version: 2026-10-21' \
    -H 'anthropic-beta: experimental-claude-tag-2026-10-21' \
    -H "Authorization: Bearer $ANTHROPIC_API_KEY" \
    -d '{
          "action": {
            "type": "allow"
          },
          "match": {
            "hosts": [
              "example.com"
            ]
          }
        }'
```

### Response (200)

```json
{
  "id": "apr_01SvpyRQK3nN6eH9uhRA7n1q",
  "action": {
    "type": "allow"
  },
  "bundle_id": "capp_011CZkZjLP1cWxj5EtMmdgbq",
  "created_at": "2026-12-01T17:00:00Z",
  "match": {
    "condition": null,
    "hosts": [
      "example.com"
    ],
    "methods": [
      "GET",
      "HEAD",
      "OPTIONS"
    ],
    "path_patterns": [
      "^/docs(/|$)"
    ],
    "ports": [
      443
    ]
  },
  "read_only": false,
  "type": "bundle_domain",
  "updated_at": "2026-12-01T17:00:00Z"
}
```