---
title: Create Deployment
url: https://platform.claude.com/docs/en/api/beta/deployments/create
---

# Create Deployment

**POST** `/v1/deployments`

Create Deployment

## Headers

- `"anthropic-version": optional string`

  The version of the Claude API you want to use.

  Read more about versioning and our version history [here](https://platform.claude.com/docs/en/api/versioning?sdk=http).

- `"anthropic-beta": optional array of AnthropicBeta`

  This endpoint is in beta: requests must send `managed-agents-2026-04-01` in this header.

  - `string`

  - `"computer-use-2024-10-22"`

  - `"computer-use-2025-01-24"`

  - `"output-128k-2025-02-19"`

  - `"mcp-client-2025-04-04"`

  - `"mcp-client-2025-11-20"`

  - `"dev-full-thinking-2025-05-14"`

  - `"interleaved-thinking-2025-05-14"`

  - `"code-execution-2025-05-22"`

  - `"context-1m-2025-08-07"`

  - `"context-management-2025-06-27"`

  - `"model-context-window-exceeded-2025-08-26"`

  - `"fast-mode-2026-02-01"`

  - `"output-300k-2026-03-24"`

  - `"user-profiles-2026-03-24"`

  - `"user-profiles-2026-08-18"`

  - `"user-profiles-2026-09-04"`

  - `"advisor-tool-2026-03-01"`

  - `"managed-agents-2026-04-01"`

  - `"dreaming-2026-04-21"`

  - `"thinking-token-count-2026-05-13"`

  - `"server-side-fallback-2026-06-01"`

  - `"server-side-fallback-2026-07-01"`

  - `"fallback-credit-2026-06-01"`

  - `"fallback-credit-2026-07-01"`

  - `"agent-memory-2026-07-22"`

  - `"mid-conversation-tool-changes-2026-07-01"`

  - `"compact-2026-01-12"`

  - `"computer-use-2025-11-24"`

  - `"mcp-tunnels-2026-06-22"`

  - `"structured-outputs-2025-11-13"`

  - `"task-budgets-2026-03-13"`

  - `"thinking-display-updates-2026-08-18"`

  - `"mid-conversation-output-config-2026-07-01"`

  - `"thinking-binding-controls-2026-08-01"`

  - `"mid-conversation-system-clear-at-2026-08-21"`

  - `"compact-2026-09-04"`

  - `"inline-tools-2026-09-15"`

  - `"mcp-client-2026-09-15"`

  - `"ce-plugins-2026-09-01"`

  - `"spend-limit-reads-2026-09-26"`

  - `"telemetry-destinations-2026-08-11"`

  - `"webhooks-2026-10-07"`

  - `"admin-user-sign-out-2026-10-08"`

  - `"message-threads-2026-08-12"`

  - `"analytics-usage-cost-2026-08-24"`

  - `"experimental-claude-tag-2026-10-21"`

  - `"admin-ip-allowlist-2026-10-22"`

  - `"ce-claude-code-managed-settings-2026-10-06"`

  - `"ce-connectors-2026-09-16"`

  - `"ce-project-tags-2026-10-09"`

  - `"efs-2026-10-01"`

  - `"google-managed-data-controls-2026-09-01"`

  - `"mcp-client-2026-11-21"`

  - `"platform-efs-attestation-2026-11-05"`

  - `"resumption-2026-10-08"`

  - `"thinking-display-titles-2026-12-01"`

  - `"user-profiles-billing-2026-10-01"`

- `"anthropic-workspace-id": optional string`

  Optional header to select the Workspace for this request. The value is a Workspace ID (for example, `wrkspc_011CZkZaBF1tNoB5wlCeusgy`).

  Only needed for credentials that can act on more than one Workspace. A credential that belongs to a specific Workspace may omit it; if sent, it must match that Workspace.

## Body parameters

- `agent: string or BetaManagedAgentsAgentParams`

  Agent to deploy. Accepts the `agent` ID string, which pins the latest version, or an `agent` object with both id and version specified. The agent must exist and not be archived.

  - `string`

  - `BetaManagedAgentsAgentParams object`

    Specification for an Agent. Provide a specific `version` or use the short-form `agent="agent_id"` for the most recent version

    - `type: "agent"`

    - `id: string`

      The `agent` ID.

      minLength: 1, maxLength: 128

    - `version: optional number`

      The specific `agent` version to use. Omit to use the latest version. Must be at least 1 if specified.

      format: int32

- `environment_id: string`

  ID of the `environment` defining the container configuration for sessions created from this deployment.

  minLength: 1, maxLength: 128

- `initial_events: array of BetaManagedAgentsDeploymentInitialEventParams`

  Events to send to each session immediately after creation. At least 1, maximum 50.

  - `BetaManagedAgentsUserMessageEventParams object`

    Parameters for sending a user message to the session.

    - `type: "user.message"`

    - `content: array of BetaManagedAgentsTextBlock or BetaManagedAgentsImageBlock or BetaManagedAgentsDocumentBlock or BetaManagedAgentsRedactedBlock`

      Array of content blocks for the user message.

      - `BetaManagedAgentsTextBlock object`

        Regular text content.

        - `type: "text"`

        - `text: string`

          The text content.

          minLength: 1

      - `BetaManagedAgentsImageBlock object`

        Image content specified directly as base64 data or as a reference via a URL.

        - `type: "image"`

        - `source: BetaManagedAgentsBase64ImageSource or BetaManagedAgentsURLImageSource or BetaManagedAgentsFileImageSource`

          The source of the image data.

          - `BetaManagedAgentsBase64ImageSource object`

            Base64-encoded image data.

            - `type: "base64"`

            - `data: string`

              Base64-encoded image data.

              minLength: 1

            - `media_type: string`

              MIME type of the image (e.g., "image/png", "image/jpeg", "image/gif", "image/webp").

              minLength: 1

          - `BetaManagedAgentsURLImageSource object`

            Image referenced by URL.

            - `type: "url"`

            - `url: string`

              URL of the image to fetch.

              minLength: 1

          - `BetaManagedAgentsFileImageSource object`

            Image referenced by file ID.

            - `type: "file"`

            - `file_id: string`

              ID of a previously uploaded file.

              minLength: 1

      - `BetaManagedAgentsDocumentBlock object`

        Document content, either specified directly as base64 data, as text, or as a reference via a URL.

        - `type: "document"`

        - `source: BetaManagedAgentsBase64DocumentSource or BetaManagedAgentsPlainTextDocumentSource or BetaManagedAgentsURLDocumentSource or BetaManagedAgentsFileDocumentSource`

          The source of the document data.

          - `BetaManagedAgentsBase64DocumentSource object`

            Base64-encoded document data.

            - `type: "base64"`

            - `data: string`

              Base64-encoded document data.

              minLength: 1

            - `media_type: string`

              MIME type of the document (e.g., "application/pdf").

              minLength: 1

          - `BetaManagedAgentsPlainTextDocumentSource object`

            Plain text document content.

            - `type: "text"`

            - `data: string`

              The plain text content.

              minLength: 1

            - `media_type: "text/plain"`

              MIME type of the text content. Must be "text/plain".

          - `BetaManagedAgentsURLDocumentSource object`

            Document referenced by URL.

            - `type: "url"`

            - `url: string`

              URL of the document to fetch.

              minLength: 1

          - `BetaManagedAgentsFileDocumentSource object`

            Document referenced by file ID.

            - `type: "file"`

            - `file_id: string`

              ID of a previously uploaded file.

              minLength: 1

        - `context: optional string or null`

          Additional context about the document for the model.

        - `title: optional string or null`

          The title of the document.

      - `BetaManagedAgentsRedactedBlock object`

        Placeholder for content withheld by Anthropic model policy.

        - `type: "redacted"`

  - `BetaManagedAgentsUserDefineOutcomeEventParams object`

    Parameters for defining an outcome the agent should work toward. The agent begins work on receipt.

    - `type: "user.define_outcome"`

    - `description: string`

      What the agent should produce. This is the task specification.

    - `rubric: BetaManagedAgentsFileRubricParams or BetaManagedAgentsTextRubricParams`

      How to grade the outcome. Text or file reference.

      - `BetaManagedAgentsFileRubricParams object`

        Rubric referenced by a file uploaded via the Files API.

        - `type: "file"`

        - `file_id: string`

          ID of the rubric file.

      - `BetaManagedAgentsTextRubricParams object`

        Rubric content provided inline as text.

        - `type: "text"`

        - `content: string`

          Rubric content. Plain text or markdown — the grader treats it as freeform text. Maximum 262144 characters.

          maxLength: 262144

    - `max_iterations: optional number or null`

      Eval→revision cycles before giving up. Default 3, max 20.

      format: int32

  - `BetaManagedAgentsSystemMessageEventParams object`

    Privileged context for the accompanying turn and all subsequent turns, appended to the session's system context as a `role: "system"` turn rather than replacing the top-level system prompt. At most one per request: it must be the final event and immediately follow the `user.message`, `user.tool_result`, or `user.custom_tool_result` it accompanies. Only supported on models that accept mid-conversation system messages.

    - `type: "system.message"`

    - `content: array of BetaManagedAgentsSystemContentBlock`

      System content blocks to append. Text-only.

      - `type: "text"`

      - `text: string`

        The text content.

        minLength: 1

- `name: string`

  Human-readable name for the deployment.

  minLength: 1, maxLength: 256

- `async_tools: optional BetaManagedAgentsSessionAsyncToolsParams`

  Whether the agent can keep working and respond to messages while its tool calls run. Applies to each session created from this deployment. With `enabled`, the request gets a 400 if a model that the agent can use does not support async tools. Defaults to `{"type": "disabled"}`.

  - `BetaManagedAgentsSessionAsyncToolsEnabledParams object`

    The agent can keep working while its tool calls run.

    - `type: "enabled"`

  - `BetaManagedAgentsSessionAsyncToolsDisabledParams object`

    The agent waits for the results of its tool calls before resuming work.

    - `type: "disabled"`

- `budget: optional BetaManagedAgentsBudgetLimit or null`

  Enforced spend ceiling stamped onto each session created from this deployment, copied at session-creation time. Omit to leave sessions uncapped. The deployment agent's model must have a public list price, or the request is rejected; a multiagent roster is re-validated in full when each fire copies the cap, which fails closed the same way.

  - `type: "limit"`

  - `max_list_cost: BetaMonetaryAmount`

    Maximum list cost the session may accrue. List price is used regardless of any negotiated discount, so the cap fires at or before the actual charge.

    - `amount: string`

      Amount in minor units of the currency, as an integer decimal string with no leading zeros: "2500" is $25.00 and "50" is fifty cents. A string rather than a number so no float rounding is ever applied.

      maxLength: 19, pattern: ^(0|[1-9]\d*)$

    - `currency: BetaCurrency`

      Uppercase ISO-4217 currency code. `USD` is the only currency currently supported; the accepted set is closed and grows only when a new currency is priced.

- `description: optional string or null`

  Description of what the deployment does.

  maxLength: 2048

- `metadata: optional map[string]`

  Arbitrary key-value metadata. Maximum 16 pairs, keys up to 64 chars, values up to 512 chars.

- `resources: optional array of BetaManagedAgentsGitHubRepositoryResourceParams or BetaManagedAgentsFileResourceParams or BetaManagedAgentsMemoryStoreResourceParam`

  Resources (e.g. repositories, files) to mount into each session's container. Maximum 500.

  - `BetaManagedAgentsGitHubRepositoryResourceParams object`

    Mount a GitHub repository into the session's container.

    - `type: "github_repository"`

    - `url: string`

      Github URL of the repository

      minLength: 1, maxLength: 2048

    - `authorization_token: optional string`

      GitHub authorization token used to clone the repository. Required for private repositories; optional for public ones.

      minLength: 1, maxLength: 4096

    - `checkout: optional BetaManagedAgentsBranchCheckout or BetaManagedAgentsCommitCheckout or null`

      Branch or commit to check out. Defaults to the repository's default branch.

      - `BetaManagedAgentsBranchCheckout object`

        - `type: "branch"`

        - `name: string`

          Branch name to check out.

          minLength: 1, maxLength: 255

      - `BetaManagedAgentsCommitCheckout object`

        - `type: "commit"`

        - `sha: string`

          Full commit SHA to check out.

          minLength: 7, maxLength: 64, pattern: ^[0-9a-fA-F]+$

    - `mount_path: optional string or null`

      Mount path in the container. Defaults to `/workspace/<repo-name>`.

      minLength: 1, maxLength: 4096

  - `BetaManagedAgentsFileResourceParams object`

    Mount a file uploaded via the Files API into the session.

    - `type: "file"`

    - `file_id: string`

      ID of a previously uploaded file.

      minLength: 1, maxLength: 128

    - `mount_path: optional string or null`

      Mount path in the container. Defaults to `/mnt/session/uploads/<file_id>`.

      minLength: 1, maxLength: 4096

  - `BetaManagedAgentsMemoryStoreResourceParam object`

    Parameters for attaching a memory store to an agent session.

    - `type: "memory_store"`

    - `memory_store_id: string`

      The memory store ID (memstore_...). Must belong to the caller's organization and workspace.

      pattern: ^memstore_[a-zA-Z0-9_]+$

    - `access: optional "read_write" or "read_only" or null`

      Access mode for the mounted store. Defaults to read_write. read_only mounts the store as a read-only filesystem.

      - `"read_write"`

      - `"read_only"`

    - `instructions: optional string or null`

      Per-attachment guidance for the agent on how to use this store. Rendered into the memory section of the system prompt. Max 4096 chars.

      maxLength: 4096

- `schedule: optional BetaManagedAgentsScheduleParams or null`

  Optional recurring cron schedule. When present, the deployment fires automatically. Both expression and timezone are required when schedule is set.

  - `type: "cron"`

  - `expression: string`

    5-field POSIX cron expression: minute hour day-of-month month day-of-week (e.g., "0 9 * * 1-5" for weekdays at 9am). Day-of-week is 0-7 where 0 and 7 both mean Sunday. Extended cron syntax - seconds or year fields, and the special characters L, W, #, and ? - is not supported, nor are predefined shortcuts (@daily).

    minLength: 1, maxLength: 256

  - `timezone: string`

    Required. IANA timezone identifier (e.g., "America/Los_Angeles", "UTC"). Validated against the IANA timezone database.

    minLength: 1

- `vault_ids: optional array of string`

  Vault IDs for stored credentials the agent can use during sessions created from this deployment. Maximum 50.

## Returns

- `BetaManagedAgentsDeployment object`

  A deployment is a configured instance of an agent — it binds the agent to everything needed to run it autonomously: an environment, credentials, initial events, and an optional schedule.

  - `type: "deployment"`

  - `id: string`

    Unique identifier for this deployment.

  - `agent: BetaManagedAgentsAgentReference`

    Reference to the agent this deployment runs, resolved to a concrete version.

    - `type: "agent"`

    - `id: string`

    - `version: number`

      format: int32

  - `archived_at: string or null`

    Time the deployment was archived. Null if not archived.

    format: date-time

  - `async_tools: BetaManagedAgentsSessionAsyncTools`

    Whether the agent can keep working and respond to messages while its tool calls run. Applies to each session created from this deployment.

    - `BetaManagedAgentsSessionAsyncToolsEnabled object`

      The agent can keep working while its tool calls run.

      - `type: "enabled"`

    - `BetaManagedAgentsSessionAsyncToolsDisabled object`

      The agent waits for the results of its tool calls before resuming work.

      - `type: "disabled"`

  - `created_at: string`

    Time the deployment was created.

    format: date-time

  - `description: string or null`

    Description of what the deployment does.

  - `environment_id: string`

    ID of the `environment` where sessions run.

  - `initial_events: array of BetaManagedAgentsDeploymentInitialEvent`

    Events sent to each session immediately after creation.

    - `BetaManagedAgentsDeploymentUserMessageEvent object`

      A user message sent to the session.

      - `type: "user.message"`

      - `content: array of BetaManagedAgentsTextBlock or BetaManagedAgentsImageBlock or BetaManagedAgentsDocumentBlock or BetaManagedAgentsRedactedBlock`

        Array of content blocks for the user message.

        - `BetaManagedAgentsTextBlock object`

          Regular text content.

          - `type: "text"`

          - `text: string`

            The text content.

            minLength: 1

        - `BetaManagedAgentsImageBlock object`

          Image content specified directly as base64 data or as a reference via a URL.

          - `type: "image"`

          - `source: BetaManagedAgentsBase64ImageSource or BetaManagedAgentsURLImageSource or BetaManagedAgentsFileImageSource`

            The source of the image data.

            - `BetaManagedAgentsBase64ImageSource object`

              Base64-encoded image data.

              - `type: "base64"`

              - `data: string`

                Base64-encoded image data.

                minLength: 1

              - `media_type: string`

                MIME type of the image (e.g., "image/png", "image/jpeg", "image/gif", "image/webp").

                minLength: 1

            - `BetaManagedAgentsURLImageSource object`

              Image referenced by URL.

              - `type: "url"`

              - `url: string`

                URL of the image to fetch.

                minLength: 1

            - `BetaManagedAgentsFileImageSource object`

              Image referenced by file ID.

              - `type: "file"`

              - `file_id: string`

                ID of a previously uploaded file.

                minLength: 1

        - `BetaManagedAgentsDocumentBlock object`

          Document content, either specified directly as base64 data, as text, or as a reference via a URL.

          - `type: "document"`

          - `source: BetaManagedAgentsBase64DocumentSource or BetaManagedAgentsPlainTextDocumentSource or BetaManagedAgentsURLDocumentSource or BetaManagedAgentsFileDocumentSource`

            The source of the document data.

            - `BetaManagedAgentsBase64DocumentSource object`

              Base64-encoded document data.

              - `type: "base64"`

              - `data: string`

                Base64-encoded document data.

                minLength: 1

              - `media_type: string`

                MIME type of the document (e.g., "application/pdf").

                minLength: 1

            - `BetaManagedAgentsPlainTextDocumentSource object`

              Plain text document content.

              - `type: "text"`

              - `data: string`

                The plain text content.

                minLength: 1

              - `media_type: "text/plain"`

                MIME type of the text content. Must be "text/plain".

            - `BetaManagedAgentsURLDocumentSource object`

              Document referenced by URL.

              - `type: "url"`

              - `url: string`

                URL of the document to fetch.

                minLength: 1

            - `BetaManagedAgentsFileDocumentSource object`

              Document referenced by file ID.

              - `type: "file"`

              - `file_id: string`

                ID of a previously uploaded file.

                minLength: 1

          - `context: optional string or null`

            Additional context about the document for the model.

          - `title: optional string or null`

            The title of the document.

        - `BetaManagedAgentsRedactedBlock object`

          Placeholder for content withheld by Anthropic model policy.

          - `type: "redacted"`

    - `BetaManagedAgentsDeploymentUserDefineOutcomeEvent object`

      An outcome the agent should work toward. The agent begins work on receipt.

      - `type: "user.define_outcome"`

      - `description: string`

        What the agent should produce. This is the task specification.

      - `rubric: BetaManagedAgentsFileRubric or BetaManagedAgentsTextRubric`

        How to grade the outcome. Text or file reference.

        - `BetaManagedAgentsFileRubric object`

          Rubric referenced by a file uploaded via the Files API.

          - `type: "file"`

          - `file_id: string`

            ID of the rubric file.

        - `BetaManagedAgentsTextRubric object`

          Rubric content provided inline as text.

          - `type: "text"`

          - `content: string`

            Rubric content. Plain text or markdown — the grader treats it as freeform text.

      - `max_iterations: optional number or null`

        Eval→revision cycles before giving up. Default 3, max 20.

        format: int32

    - `BetaManagedAgentsDeploymentSystemMessageEvent object`

      Privileged context for the accompanying turn and all subsequent turns, appended to the session's system context as a `role: "system"` turn rather than replacing the top-level system prompt.

      - `type: "system.message"`

      - `content: array of BetaManagedAgentsSystemContentBlock`

        System content blocks to append. Text-only.

        - `type: "text"`

        - `text: string`

          The text content.

          minLength: 1

  - `metadata: map[string]`

    Arbitrary key-value metadata. Maximum 16 pairs.

  - `name: string`

    Human-readable name.

  - `paused_reason: BetaManagedAgentsDeploymentPausedReason or null`

    Why the deployment is `paused`. Non-null exactly when `status` is `paused`; null otherwise.

    - `BetaManagedAgentsManualDeploymentPausedReason object`

      The caller invoked the pause endpoint on the deployment.

      - `type: "manual"`

    - `BetaManagedAgentsErrorDeploymentPausedReason object`

      A scheduled fire recorded a failed run whose error auto-pauses the deployment.

      - `type: "error"`

      - `error: BetaManagedAgentsDeploymentPausedReasonErrorObject`

        The failed run's error.

        - `BetaManagedAgentsEnvironmentArchivedDeploymentPausedReasonErrorObject object`

          The deployment's environment was archived.

          - `type: "environment_archived_error"`

        - `BetaManagedAgentsAgentArchivedDeploymentPausedReasonErrorObject object`

          The deployment's agent was archived.

          - `type: "agent_archived_error"`

        - `BetaManagedAgentsEnvironmentNotFoundDeploymentPausedReasonErrorObject object`

          The deployment's environment no longer exists.

          - `type: "environment_not_found_error"`

        - `BetaManagedAgentsVaultNotFoundDeploymentPausedReasonErrorObject object`

          A vault referenced by the deployment no longer exists.

          - `type: "vault_not_found_error"`

        - `BetaManagedAgentsFileNotFoundDeploymentPausedReasonErrorObject object`

          A file resource referenced by the deployment no longer exists.

          - `type: "file_not_found_error"`

        - `BetaManagedAgentsSessionResourceNotFoundDeploymentPausedReasonErrorObject object`

          A referenced resource no longer exists and its kind was not reported.

          - `type: "session_resource_not_found_error"`

        - `BetaManagedAgentsWorkspaceArchivedDeploymentPausedReasonErrorObject object`

          The deployment's workspace was archived.

          - `type: "workspace_archived_error"`

        - `BetaManagedAgentsOrganizationDisabledDeploymentPausedReasonErrorObject object`

          The deployment's organization is disabled.

          - `type: "organization_disabled_error"`

        - `BetaManagedAgentsMemoryStoreArchivedDeploymentPausedReasonErrorObject object`

          A memory store referenced by the deployment is archived.

          - `type: "memory_store_archived_error"`

        - `BetaManagedAgentsSkillNotFoundDeploymentPausedReasonErrorObject object`

          A skill referenced by the deployment's agent no longer exists.

          - `type: "skill_not_found_error"`

        - `BetaManagedAgentsVaultArchivedDeploymentPausedReasonErrorObject object`

          A vault referenced by the deployment is archived.

          - `type: "vault_archived_error"`

        - `BetaManagedAgentsUnknownDeploymentPausedReasonErrorObject object`

          An unrecognized error auto-paused the deployment. A fallback variant; matches a run whose `error.type` is `unknown_error`.

          - `type: "unknown_error"`

        - `BetaManagedAgentsSelfHostedResourcesUnsupportedDeploymentPausedReasonErrorObject object`

          The deployment configures resources, but its environment is self-hosted and cannot mount them.

          - `type: "self_hosted_resources_unsupported_error"`

        - `BetaManagedAgentsMCPEgressBlockedDeploymentPausedReasonErrorObject object`

          An MCP server host used by the deployment's agent is blocked by the environment's network policy.

          - `type: "mcp_egress_blocked_error"`

  - `resources: array of BetaManagedAgentsSessionResourceConfig`

    Resources attached to sessions created from this deployment. Echoes the input minus write-only credentials.

    - `BetaManagedAgentsGitHubRepositoryResourceConfig object`

      A GitHub repository mounted into each session's container. The authorization token is write-only and never returned.

      - `type: "github_repository"`

      - `url: string`

        Github URL of the repository

      - `checkout: optional BetaManagedAgentsBranchCheckout or BetaManagedAgentsCommitCheckout or null`

        Branch or commit to check out. Defaults to the repository's default branch.

        - `BetaManagedAgentsBranchCheckout object`

          - `type: "branch"`

          - `name: string`

            Branch name to check out.

            minLength: 1, maxLength: 255

        - `BetaManagedAgentsCommitCheckout object`

          - `type: "commit"`

          - `sha: string`

            Full commit SHA to check out.

            minLength: 7, maxLength: 64, pattern: ^[0-9a-fA-F]+$

      - `mount_path: optional string or null`

        Mount path in the container. Defaults to `/workspace/<repo-name>`.

    - `BetaManagedAgentsFileResourceConfig object`

      A file mounted into each session's container.

      - `type: "file"`

      - `file_id: string`

        ID of a previously uploaded file.

      - `mount_path: optional string or null`

        Mount path in the container. Defaults to `/mnt/session/uploads/<file_id>`.

    - `BetaManagedAgentsMemoryStoreResourceConfig object`

      A memory store attached to each session created from this deployment.

      - `type: "memory_store"`

      - `memory_store_id: string`

        The memory store ID (memstore_...). Must belong to the caller's organization and workspace.

      - `access: optional "read_write" or "read_only" or null`

        Access mode for the mounted store. Defaults to `read_write`. `read_only` mounts the store as a read-only filesystem.

        - `"read_write"`

        - `"read_only"`

      - `instructions: optional string or null`

        Per-attachment guidance for the agent on how to use this store. Rendered into the memory section of the system prompt. Max 4096 chars.

  - `schedule: BetaManagedAgentsSchedule or null`

    Recurring cron schedule. Presence enables scheduled execution; null means manual-only. Includes computed timestamps (next fire times, last run) on the cron variant.

    - `type: "cron"`

    - `expression: string`

      5-field POSIX cron expression: minute hour day-of-month month day-of-week (e.g., "0 9 * * 1-5" for weekdays at 9am). Day-of-week is 0-7 where 0 and 7 both mean Sunday. Extended cron syntax - seconds or year fields, and the special characters L, W, #, and ? - is not supported, nor are predefined shortcuts (@daily).

      minLength: 1, maxLength: 256

    - `timezone: string`

      IANA timezone identifier (e.g., "America/Los_Angeles", "UTC").

      minLength: 1

    - `last_run_at: optional string or null`

      Time the most recent scheduled run actually started. Null until one completes; preserved after the deployment is archived. Manual runs do not update this.

      format: date-time

    - `upcoming_runs_at: optional array of string`

      Up to 5 timestamps of upcoming cron occurrences. Non-empty for active and paused deployments (reflects what the schedule would do if unpaused); empty once the deployment is archived (`archived_at` set). Each fire is offset by a small per-schedule jitter, so a run will actually start at or shortly after its listed time.

  - `status: BetaManagedAgentsDeploymentStatus`

    Computed status of the deployment: `active` or `paused`. Archived deployments report `active` with `archived_at` set.

    - `"active"`

      The deployment is active and can run sessions. Archived deployments also report this status; check `archived_at` to distinguish them.

    - `"paused"`

      The deployment is paused. Autonomous triggers are suppressed; manual runs are still permitted.

  - `updated_at: string`

    Time the deployment was last updated.

    format: date-time

  - `vault_ids: array of string`

    Vault IDs supplying stored credentials for sessions created from this deployment.

  - `budget: optional BetaManagedAgentsBudgetLimit or null`

    Spend ceiling stamped onto each session created from this deployment. Absent when no budget is set.

    - `type: "limit"`

    - `max_list_cost: BetaMonetaryAmount`

      Maximum list cost the session may accrue. List price is used regardless of any negotiated discount, so the cap fires at or before the actual charge.

      - `amount: string`

        Amount in minor units of the currency, as an integer decimal string with no leading zeros: "2500" is $25.00 and "50" is fifty cents. A string rather than a number so no float rounding is ever applied.

        maxLength: 19, pattern: ^(0|[1-9]\d*)$

      - `currency: BetaCurrency`

        Uppercase ISO-4217 currency code. `USD` is the only currency currently supported; the accepted set is closed and grows only when a new currency is priced.

## Example

```bash
curl https://api.anthropic.com/v1/deployments \
    -H 'Content-Type: application/json' \
    -H 'anthropic-version: 2026-10-21' \
    -H 'anthropic-beta: managed-agents-2026-04-01' \
    -H "Authorization: Bearer $ANTHROPIC_API_KEY" \
    -d '{
          "agent": {
            "id": "agent_011CZkYpogX7uDKUyvBTophP",
            "type": "agent"
          },
          "environment_id": "env_011CZkZ9X2dpNyB7HsEFoRfW",
          "initial_events": [
            {
              "content": [
                {
                  "text": "Compile yesterday'\''s orders into report.md.",
                  "type": "text"
                }
              ],
              "type": "user.message"
            }
          ],
          "name": "Daily order report",
          "schedule": {
            "expression": "0 9 * * 1-5",
            "timezone": "America/Los_Angeles",
            "type": "cron"
          }
        }'
```

### Response (200)

```json
{
  "id": "depl_011CZkZcDH3vPqd7xnEfwTai",
  "agent": {
    "id": "agent_011CZkYpogX7uDKUyvBTophP",
    "type": "agent",
    "version": 1
  },
  "archived_at": null,
  "async_tools": {
    "type": "disabled"
  },
  "created_at": "2026-03-15T10:00:00Z",
  "description": "Compiles yesterday's orders into a report every weekday morning.",
  "environment_id": "env_011CZkZ9X2dpNyB7HsEFoRfW",
  "initial_events": [
    {
      "content": [
        {
          "text": "Compile yesterday's orders into report.md.",
          "type": "text"
        }
      ],
      "type": "user.message"
    }
  ],
  "metadata": {},
  "name": "Daily order report",
  "paused_reason": null,
  "resources": [],
  "schedule": {
    "expression": "0 9 * * 1-5",
    "timezone": "America/Los_Angeles",
    "type": "cron",
    "last_run_at": "2026-03-16T16:00:09Z",
    "upcoming_runs_at": [
      "2026-03-17T16:00:00Z",
      "2026-03-18T16:00:00Z"
    ]
  },
  "status": "active",
  "type": "deployment",
  "updated_at": "2026-03-15T10:00:00Z",
  "vault_ids": [
    "vlt_011CZkZDLs7fYzm1hXNPeRjv"
  ],
  "budget": {
    "max_list_cost": {
      "amount": "2500",
      "currency": "USD"
    },
    "type": "limit"
  }
}
```

## Example (Claude Platform on AWS)

```bash
curl https://aws-external-anthropic.$AWS_REGION.api.aws/v1/deployments \
    -H 'Content-Type: application/json' \
    -H 'anthropic-version: 2026-10-21' \
    -H 'anthropic-beta: managed-agents-2026-04-01' \
    --aws-sigv4 "aws:amz:$AWS_REGION:aws-external-anthropic" \
    --user "$AWS_ACCESS_KEY_ID:$AWS_SECRET_ACCESS_KEY" \
    -H "x-amz-security-token: $AWS_SESSION_TOKEN" \
    -H "anthropic-workspace-id: $ANTHROPIC_AWS_WORKSPACE_ID" \
    -d '{
          "agent": {
            "id": "agent_011CZkYpogX7uDKUyvBTophP",
            "type": "agent"
          },
          "environment_id": "env_011CZkZ9X2dpNyB7HsEFoRfW",
          "initial_events": [
            {
              "content": [
                {
                  "text": "Compile yesterday'\''s orders into report.md.",
                  "type": "text"
                }
              ],
              "type": "user.message"
            }
          ],
          "name": "Daily order report",
          "schedule": {
            "expression": "0 9 * * 1-5",
            "timezone": "America/Los_Angeles",
            "type": "cron"
          }
        }'
```

## Example (Google Cloud, Anthropic managed)

```bash
curl https://claude.googleapis.com/v1/projects/$ANTHROPIC_GOOGLE_CLOUD_PROJECT/locations/global/workspaces/$ANTHROPIC_GOOGLE_CLOUD_WORKSPACE_ID/invoke/v1/deployments \
    -H 'Content-Type: application/json' \
    -H 'anthropic-version: 2026-10-21' \
    -H 'anthropic-beta: managed-agents-2026-04-01' \
    -H "Authorization: Bearer $(gcloud auth application-default print-access-token)" \
    -d '{
          "agent": {
            "id": "agent_011CZkYpogX7uDKUyvBTophP",
            "type": "agent"
          },
          "environment_id": "env_011CZkZ9X2dpNyB7HsEFoRfW",
          "initial_events": [
            {
              "content": [
                {
                  "text": "Compile yesterday'\''s orders into report.md.",
                  "type": "text"
                }
              ],
              "type": "user.message"
            }
          ],
          "name": "Daily order report",
          "schedule": {
            "expression": "0 9 * * 1-5",
            "timezone": "America/Los_Angeles",
            "type": "cron"
          }
        }'
```