---
title: Create Enrollment URL
url: https://platform.claude.com/docs/en/api/beta/user_profiles/create_enrollment_url
---

# Create Enrollment URL

**POST** `/v1/user_profiles/{user_profile_id}/enrollment_url`

Create a link that sends the profile's end customer to the Verification Portal from Claude Platform on AWS.

On the Claude API, create an action URL instead. See [Send an end customer a link to the Verification Portal](https://platform.claude.com/docs/en/manage-claude/user-profiles-verification-portal?sdk=http) for when to create the link and what the end customer sees.

## Path parameters

- `user_profile_id: string`

  The ID of the user profile to create an enrollment URL for (`uprof_...`).

## Headers

- `"anthropic-version": optional string`

  The version of the Claude API you want to use.

  Read more about versioning and our version history [here](https://platform.claude.com/docs/en/api/versioning?sdk=http).

- `"anthropic-beta": optional array of AnthropicBeta`

  Optional header to specify the beta version(s) you want to use.

  - `string`

  - `"computer-use-2024-10-22"`

  - `"computer-use-2025-01-24"`

  - `"output-128k-2025-02-19"`

  - `"mcp-client-2025-04-04"`

  - `"mcp-client-2025-11-20"`

  - `"dev-full-thinking-2025-05-14"`

  - `"interleaved-thinking-2025-05-14"`

  - `"code-execution-2025-05-22"`

  - `"context-1m-2025-08-07"`

  - `"context-management-2025-06-27"`

  - `"model-context-window-exceeded-2025-08-26"`

  - `"fast-mode-2026-02-01"`

  - `"output-300k-2026-03-24"`

  - `"user-profiles-2026-03-24"`

  - `"user-profiles-2026-08-18"`

  - `"user-profiles-2026-09-04"`

  - `"advisor-tool-2026-03-01"`

  - `"managed-agents-2026-04-01"`

  - `"dreaming-2026-04-21"`

  - `"thinking-token-count-2026-05-13"`

  - `"server-side-fallback-2026-06-01"`

  - `"server-side-fallback-2026-07-01"`

  - `"fallback-credit-2026-06-01"`

  - `"fallback-credit-2026-07-01"`

  - `"agent-memory-2026-07-22"`

  - `"mid-conversation-tool-changes-2026-07-01"`

  - `"compact-2026-01-12"`

  - `"computer-use-2025-11-24"`

  - `"mcp-tunnels-2026-06-22"`

  - `"structured-outputs-2025-11-13"`

  - `"task-budgets-2026-03-13"`

  - `"thinking-display-updates-2026-08-18"`

  - `"mid-conversation-output-config-2026-07-01"`

  - `"thinking-binding-controls-2026-08-01"`

  - `"mid-conversation-system-clear-at-2026-08-21"`

  - `"compact-2026-09-04"`

  - `"inline-tools-2026-09-15"`

  - `"mcp-client-2026-09-15"`

  - `"ce-plugins-2026-09-01"`

  - `"spend-limit-reads-2026-09-26"`

  - `"telemetry-destinations-2026-08-11"`

  - `"webhooks-2026-10-07"`

  - `"admin-user-sign-out-2026-10-08"`

  - `"message-threads-2026-08-12"`

  - `"analytics-usage-cost-2026-08-24"`

  - `"experimental-claude-tag-2026-10-21"`

  - `"admin-ip-allowlist-2026-10-22"`

  - `"ce-claude-code-managed-settings-2026-10-06"`

  - `"ce-connectors-2026-09-16"`

  - `"ce-project-tags-2026-10-09"`

  - `"efs-2026-10-01"`

  - `"google-managed-data-controls-2026-09-01"`

  - `"mcp-client-2026-11-21"`

  - `"platform-efs-attestation-2026-11-05"`

  - `"resumption-2026-10-08"`

  - `"thinking-display-titles-2026-12-01"`

  - `"user-profiles-billing-2026-10-01"`

- `"anthropic-workspace-id": optional string`

  Optional header to select the Workspace for this request. The value is a Workspace ID (for example, `wrkspc_011CZkZaBF1tNoB5wlCeusgy`).

  Only needed for credentials that can act on more than one Workspace. A credential that belongs to a specific Workspace may omit it; if sent, it must match that Workspace.

## Returns

- `BetaUserProfileEnrollmentURL object`

  A URL to give to the entity that a user profile represents, so that the entity can enroll in a program.

  - `type: "enrollment_url"`

    Object type. Always `enrollment_url`.

  - `expires_at: string`

    When this enrollment URL expires, in RFC 3339 format.

    format: date-time

  - `url: string`

    Enrollment URL to send to the end user. Valid until `expires_at`.

## Example

```bash
curl https://api.anthropic.com/v1/user_profiles/$USER_PROFILE_ID/enrollment_url \
    -X POST \
    -H 'Content-Length: 0' \
    -H 'anthropic-version: 2026-10-21' \
    -H "Authorization: Bearer $ANTHROPIC_API_KEY"
```

### Response (200)

```json
{
  "expires_at": "2026-03-15T10:15:00Z",
  "type": "enrollment_url",
  "url": "https://platform.claude.com/user-profiles/enrollment/M3J0bGJxZ2ppMnptbnB1"
}
```

## Example (Claude Platform on AWS)

```bash
curl https://aws-external-anthropic.$AWS_REGION.api.aws/v1/user_profiles/$USER_PROFILE_ID/enrollment_url \
    -X POST \
    -H 'anthropic-version: 2026-10-21' \
    --aws-sigv4 "aws:amz:$AWS_REGION:aws-external-anthropic" \
    --user "$AWS_ACCESS_KEY_ID:$AWS_SECRET_ACCESS_KEY" \
    -H "x-amz-security-token: $AWS_SESSION_TOKEN" \
    -H "anthropic-workspace-id: $ANTHROPIC_AWS_WORKSPACE_ID"
```

## Example (Google Cloud, Anthropic managed)

```bash
curl https://claude.googleapis.com/v1/projects/$ANTHROPIC_GOOGLE_CLOUD_PROJECT/locations/global/claudeOrganization/invoke/v1/user_profiles/$USER_PROFILE_ID/enrollment_url \
    -X POST \
    -H 'Content-Length: 0' \
    -H 'anthropic-version: 2026-10-21' \
    -H "Authorization: Bearer $(gcloud auth application-default print-access-token)"
```