---
title: Create Environment
url: https://platform.claude.com/docs/en/api/beta/environments/create
---

# Create Environment

**POST** `/v1/environments`

Create a new environment with the specified configuration.

## Headers

- `"anthropic-version": optional string`

  The version of the Claude API you want to use.

  Read more about versioning and our version history [here](https://platform.claude.com/docs/en/api/versioning?sdk=http).

- `"anthropic-beta": optional array of AnthropicBeta`

  Optional header to specify the beta version(s) you want to use.

  - `string`

  - `"computer-use-2024-10-22"`

  - `"computer-use-2025-01-24"`

  - `"output-128k-2025-02-19"`

  - `"mcp-client-2025-04-04"`

  - `"mcp-client-2025-11-20"`

  - `"dev-full-thinking-2025-05-14"`

  - `"interleaved-thinking-2025-05-14"`

  - `"code-execution-2025-05-22"`

  - `"context-1m-2025-08-07"`

  - `"context-management-2025-06-27"`

  - `"model-context-window-exceeded-2025-08-26"`

  - `"fast-mode-2026-02-01"`

  - `"output-300k-2026-03-24"`

  - `"user-profiles-2026-03-24"`

  - `"user-profiles-2026-08-18"`

  - `"user-profiles-2026-09-04"`

  - `"advisor-tool-2026-03-01"`

  - `"managed-agents-2026-04-01"`

  - `"dreaming-2026-04-21"`

  - `"thinking-token-count-2026-05-13"`

  - `"server-side-fallback-2026-06-01"`

  - `"server-side-fallback-2026-07-01"`

  - `"fallback-credit-2026-06-01"`

  - `"fallback-credit-2026-07-01"`

  - `"agent-memory-2026-07-22"`

  - `"mid-conversation-tool-changes-2026-07-01"`

  - `"compact-2026-01-12"`

  - `"computer-use-2025-11-24"`

  - `"mcp-tunnels-2026-06-22"`

  - `"structured-outputs-2025-11-13"`

  - `"task-budgets-2026-03-13"`

  - `"thinking-display-updates-2026-08-18"`

  - `"mid-conversation-output-config-2026-07-01"`

  - `"thinking-binding-controls-2026-08-01"`

  - `"mid-conversation-system-clear-at-2026-08-21"`

  - `"compact-2026-09-04"`

  - `"inline-tools-2026-09-15"`

  - `"mcp-client-2026-09-15"`

  - `"ce-plugins-2026-09-01"`

  - `"spend-limit-reads-2026-09-26"`

  - `"telemetry-destinations-2026-08-11"`

  - `"webhooks-2026-10-07"`

  - `"admin-user-sign-out-2026-10-08"`

  - `"message-threads-2026-08-12"`

  - `"analytics-usage-cost-2026-08-24"`

  - `"experimental-claude-tag-2026-10-21"`

  - `"admin-ip-allowlist-2026-10-22"`

  - `"ce-claude-code-managed-settings-2026-10-06"`

  - `"ce-connectors-2026-09-16"`

  - `"ce-project-tags-2026-10-09"`

  - `"efs-2026-10-01"`

  - `"google-managed-data-controls-2026-09-01"`

  - `"mcp-client-2026-11-21"`

  - `"platform-efs-attestation-2026-11-05"`

  - `"resumption-2026-10-08"`

  - `"thinking-display-titles-2026-12-01"`

  - `"user-profiles-billing-2026-10-01"`

- `"anthropic-workspace-id": optional string`

  Optional header to select the Workspace for this request. The value is a Workspace ID (for example, `wrkspc_011CZkZaBF1tNoB5wlCeusgy`).

  Only needed for credentials that can act on more than one Workspace. A credential that belongs to a specific Workspace may omit it; if sent, it must match that Workspace.

## Body parameters

- `name: string`

  Human-readable name for the environment

  minLength: 1, maxLength: 256

- `config: optional BetaCloudConfigParams or BetaSelfHostedConfigParams or null`

  Environment configuration

  - `BetaCloudConfigParams object`

    Request params for `cloud` environment configuration.

    Fields default to null; on update, omitted fields preserve the
    existing value.

    - `type: "cloud"`

      Environment type

    - `networking: optional BetaUnrestrictedNetwork or BetaLimitedNetworkParams or null`

      Network configuration policy. Omit on update to preserve the existing value.

      - `BetaUnrestrictedNetwork object`

        Unrestricted network access.

        - `type: "unrestricted"`

          Network policy type

      - `BetaLimitedNetworkParams object`

        Limited network request params.

        Fields default to null; on update, omitted fields preserve the
        existing value.

        - `type: "limited"`

          Network policy type

        - `allow_mcp_servers: optional boolean or null`

          Permits outbound access to MCP server endpoints configured on the agent, beyond those listed in the `allowed_hosts` array. Defaults to `false`.

        - `allow_package_managers: optional boolean or null`

          Permits outbound access to public package registries (PyPI, npm, etc.) beyond those listed in the `allowed_hosts` array. Defaults to `false` on creation. Must be `true` when `packages` are specified.

        - `allowed_hosts: optional array of string or null`

          Specifies domains the container can reach.

    - `packages: optional BetaPackagesParams or null`

      Package manager configuration. Under `limited` networking, requires `networking.allow_package_managers` to be `true`. Omit on update to preserve the existing value.

      - `type: optional "packages"`

        Package configuration type

        default: packages

      - `apt: optional array of string or null`

        Ubuntu/Debian packages to install

      - `cargo: optional array of string or null`

        Rust packages to install

      - `gem: optional array of string or null`

        Ruby packages to install

      - `go: optional array of string or null`

        Go packages to install

      - `npm: optional array of string or null`

        Node.js packages to install

      - `pip: optional array of string or null`

        Python packages to install

  - `BetaSelfHostedConfigParams object`

    Request params for `self_hosted` environment configuration.

    - `type: "self_hosted"`

      Environment type

- `description: optional string or null`

  Optional description of the environment

  maxLength: 1024

- `metadata: optional map[string]`

  User-provided metadata key-value pairs

- `scope: optional "organization" or "account" or null`

  The visibility scope for this environment. 'organization' makes the environment visible to all accounts. 'account' restricts visibility to the owning account only. API organizations support only 'organization'; 'account' is rejected. If not specified, defaults based on organization type.

  - `"organization"`

  - `"account"`

## Returns

- `BetaEnvironment object`

  Unified Environment resource for both cloud and self-hosted environments.

  - `type: "environment"`

    The type of object (always 'environment')

    default: environment

  - `id: string`

    Environment identifier (e.g., 'env_...')

  - `archived_at: string or null`

    RFC 3339 timestamp when environment was archived, or null if not archived

  - `config: BetaCloudConfig or BetaSelfHostedConfig`

    Environment configuration (either Anthropic Cloud or self-hosted)

    - `BetaCloudConfig object`

      `cloud` environment configuration.

      - `type: "cloud"`

        Environment type

      - `networking: BetaUnrestrictedNetwork or BetaLimitedNetwork`

        Network configuration policy.

        - `BetaUnrestrictedNetwork object`

          Unrestricted network access.

          - `type: "unrestricted"`

            Network policy type

        - `BetaLimitedNetwork object`

          Limited network access.

          - `type: "limited"`

            Network policy type

          - `allow_mcp_servers: boolean`

            Permits outbound access to MCP server endpoints configured on the agent, beyond those listed in the `allowed_hosts` array.

          - `allow_package_managers: boolean`

            Permits outbound access to public package registries (PyPI, npm, etc.) beyond those listed in the `allowed_hosts` array.

          - `allowed_hosts: array of string`

            Specifies domains the container can reach.

      - `packages: BetaPackages`

        Package manager configuration.

        - `type: optional "packages"`

          Package configuration type

          default: packages

        - `apt: array of string`

          Ubuntu/Debian packages to install

        - `cargo: array of string`

          Rust packages to install

        - `gem: array of string`

          Ruby packages to install

        - `go: array of string`

          Go packages to install

        - `npm: array of string`

          Node.js packages to install

        - `pip: array of string`

          Python packages to install

    - `BetaSelfHostedConfig object`

      Configuration for self-hosted environments.

      - `type: "self_hosted"`

        Environment type

  - `created_at: string`

    RFC 3339 timestamp when environment was created

  - `description: string or null`

    User-provided description for the environment; null when unset

  - `metadata: map[string]`

    User-provided metadata key-value pairs

  - `name: string`

    Human-readable name for the environment

  - `updated_at: string`

    RFC 3339 timestamp when environment was last updated

  - `scope: optional "organization" or "account"`

    The visibility scope for this environment. 'organization' means visible to all accounts. 'account' means visible only to the owning account.

    - `"organization"`

    - `"account"`

## Errors

Any method can also return the general [HTTP errors](https://platform.claude.com/docs/en/api/errors?sdk=http).

Each code below is the value of `error.details.error_code` in the response body.

- `claude_code_key_creator_not_member` (HTTP status 400)

  The API key belongs to the Claude Code workspace, and the user who created it is no longer a member of the organization or of that workspace.

- `organization_on_hold` (HTTP status 400)

  Anthropic has disabled the organization for trust and safety reasons. An organization disabled for any other reason, such as billing, does not get this code. `appeal_url`, when present, is where the organization can appeal.

- `environment_create_disabled` (HTTP status 403)

  Anthropic has turned off creating environments for this organization. Existing environments still work.

## Example

```bash
curl https://api.anthropic.com/v1/environments \
    -H 'Content-Type: application/json' \
    -H 'anthropic-version: 2026-10-21' \
    -H 'anthropic-beta: managed-agents-2026-04-01' \
    -H "Authorization: Bearer $ANTHROPIC_API_KEY" \
    -d '{
          "name": "python-data-analysis",
          "config": {
            "type": "cloud",
            "networking": {
              "type": "limited",
              "allow_package_managers": true,
              "allowed_hosts": [
                "api.example.com"
              ]
            },
            "packages": {
              "pip": [
                "pandas",
                "numpy"
              ]
            }
          },
          "description": "Python environment with data-analysis packages."
        }'
```

### Response (200)

```json
{
  "id": "env_011CZkZ9X2dpNyB7HsEFoRfW",
  "archived_at": null,
  "config": {
    "networking": {
      "allow_mcp_servers": false,
      "allow_package_managers": true,
      "allowed_hosts": [
        "api.example.com"
      ],
      "type": "limited"
    },
    "packages": {
      "apt": [],
      "cargo": [],
      "gem": [],
      "go": [],
      "npm": [],
      "pip": [
        "pandas",
        "numpy"
      ],
      "type": "packages"
    },
    "type": "cloud"
  },
  "created_at": "2026-03-15T10:00:00Z",
  "description": "Python environment with data-analysis packages.",
  "metadata": {},
  "name": "python-data-analysis",
  "type": "environment",
  "updated_at": "2026-03-15T10:00:00Z",
  "scope": "organization"
}
```

## Example (Claude Platform on AWS)

```bash
curl https://aws-external-anthropic.$AWS_REGION.api.aws/v1/environments \
    -H 'Content-Type: application/json' \
    -H 'anthropic-version: 2026-10-21' \
    -H 'anthropic-beta: managed-agents-2026-04-01' \
    --aws-sigv4 "aws:amz:$AWS_REGION:aws-external-anthropic" \
    --user "$AWS_ACCESS_KEY_ID:$AWS_SECRET_ACCESS_KEY" \
    -H "x-amz-security-token: $AWS_SESSION_TOKEN" \
    -H "anthropic-workspace-id: $ANTHROPIC_AWS_WORKSPACE_ID" \
    -d '{
          "name": "python-data-analysis",
          "config": {
            "type": "cloud",
            "networking": {
              "type": "limited",
              "allow_package_managers": true,
              "allowed_hosts": [
                "api.example.com"
              ]
            },
            "packages": {
              "pip": [
                "pandas",
                "numpy"
              ]
            }
          },
          "description": "Python environment with data-analysis packages."
        }'
```

## Example (Google Cloud, Anthropic managed)

```bash
curl https://claude.googleapis.com/v1/projects/$ANTHROPIC_GOOGLE_CLOUD_PROJECT/locations/global/workspaces/$ANTHROPIC_GOOGLE_CLOUD_WORKSPACE_ID/invoke/v1/environments \
    -H 'Content-Type: application/json' \
    -H 'anthropic-version: 2026-10-21' \
    -H 'anthropic-beta: managed-agents-2026-04-01' \
    -H "Authorization: Bearer $(gcloud auth application-default print-access-token)" \
    -d '{
          "name": "python-data-analysis",
          "config": {
            "type": "cloud",
            "networking": {
              "type": "limited",
              "allow_package_managers": true,
              "allowed_hosts": [
                "api.example.com"
              ]
            },
            "packages": {
              "pip": [
                "pandas",
                "numpy"
              ]
            }
          },
          "description": "Python environment with data-analysis packages."
        }'
```