---
title: Create External Key
url: https://platform.claude.com/docs/en/api/beta/organization/external_keys/create
---

# Create External Key

**POST** `/v1/organizations/external_keys`

Create an external key config owned by the caller's organization.

## Headers

- `"anthropic-version": optional string`

  The version of the Claude API you want to use.

  Read more about versioning and our version history [here](https://platform.claude.com/docs/en/api/versioning?sdk=http).

## Body parameters

- `provider_config: BetaAWSExternalKeyConfig or BetaGCPExternalKeyConfig or BetaAzureExternalKeyConfigParam`

  KMS provider identity and auth coordinates.

  - `BetaAWSExternalKeyConfig object`

    - `type: "aws"`

    - `kms_arn: string`

      Full ARN of the AWS KMS key. On Claude Platform on AWS, alias ARNs are rejected, and your organization's own key must be a single-Region key.

      maxLength: 2048

    - `region: optional string or null`

      AWS region. Derived from `kms_arn` if omitted.

    - `role_arn: optional string or null`

      **Deprecated**: Leave this field out.

      IAM role ARN. This field is ignored.

  - `BetaGCPExternalKeyConfig object`

    - `type: "gcp"`

    - `key_name: string`

      Full resource name of the Cloud KMS key.

  - `BetaAzureExternalKeyConfigParam object`

    Azure Key Vault provider configuration.

    - `type: "azure"`

    - `key_name: string`

      Name of the key within the vault.

    - `tenant_id: string`

      Azure AD tenant ID.

    - `vault_uri: string`

      Key Vault data-plane URI — `https://{vault-name}.vault.azure.net` or `https://{hsm-name}.managedhsm.azure.net`.

    - `client_id: optional string or null`

      Azure AD application (client) ID. Omit to use Anthropic's multitenant app. Provide only if using a single-tenant app registration in the customer's directory.

- `display_name: optional string or null`

  Human-friendly display name.

  minLength: 1, maxLength: 255

- `geo: optional "us"`

  Data residency geo. Only `us` is supported.

- `user_profile_id: optional string or null`

  ID of a user profile to bind the key to. A user profile represents one of your customers: bind a customer's key to that customer's user profile. A key bound to a user profile can only be attached to a Workspace that has the same user profile, and the binding cannot be changed later. Omit this field only for your organization's own key, never a customer's. A key created without a user profile ID can't be attached to a Workspace that has a user profile, and you can't add one to the key later.

## Returns

- `BetaExternalKey object`

  CMEK external key config belonging to the caller's organization.

  Configs are organization-scoped. Workspaces attach to a config; once any
  workspace references it, the provider fields become effectively immutable
  (existing encrypted data needs the config for decrypt).

  - `type: "external_key"`

    default: external_key

  - `id: string`

    Identifier of the external key config: a tagged ID prefixed `ekey_`, or, on Claude Platform on AWS, an AWS KMS key's ARN.

  - `attachment: BetaExternalKeyAttachedAttachment or BetaExternalKeyUnattachedAttachment`

    Whether any workspace uses this config to encrypt its data — counting live and archived workspaces (an archived workspace's data remains encrypted under the config), excluding deleted ones. Only an attached config is used by the encryption path; an `unattached` config is inert and can be deleted.

    - `BetaExternalKeyAttachedAttachment object`

      - `type: "attached"`

        default: attached

    - `BetaExternalKeyUnattachedAttachment object`

      - `type: "unattached"`

        default: unattached

  - `created_at: string`

    format: date-time

  - `display_name: string or null`

    Human-friendly display name. Null if none was set.

  - `geo: string`

    Data residency geo. Selects the region this key is used in.

  - `provider_config: BetaAWSExternalKeyConfig or BetaGCPExternalKeyConfig or BetaAzureExternalKeyConfig`

    KMS provider identity and auth coordinates.

    - `BetaAWSExternalKeyConfig object`

      - `type: "aws"`

      - `kms_arn: string`

        Full ARN of the AWS KMS key. On Claude Platform on AWS, alias ARNs are rejected, and your organization's own key must be a single-Region key.

        maxLength: 2048

      - `region: optional string or null`

        AWS region. Derived from `kms_arn` if omitted.

      - `role_arn: optional string or null`

        **Deprecated**: Leave this field out.

        IAM role ARN. This field is ignored.

    - `BetaGCPExternalKeyConfig object`

      - `type: "gcp"`

      - `key_name: string`

        Full resource name of the Cloud KMS key.

    - `BetaAzureExternalKeyConfig object`

      - `type: "azure"`

      - `key_name: string`

        Name of the key within the vault.

      - `tenant_id: string`

        Azure AD tenant ID.

      - `vault_uri: string`

        Key Vault data-plane URI — `https://{vault-name}.vault.azure.net` or `https://{hsm-name}.managedhsm.azure.net`.

      - `client_id: optional string or null`

        Azure AD application (client) ID. Omit to use Anthropic's multitenant app. Provide only if using a single-tenant app registration in the customer's directory.

  - `updated_at: string`

    format: date-time

  - `user_profile_id: string or null`

    ID of the user profile the key is bound to, or null if the key is not bound to one. A key bound to a user profile can only be attached to a Workspace that has the same user profile. A key that isn't bound can only be attached to a Workspace that has no user profile.

## Errors

Any method can also return the general [HTTP errors](https://platform.claude.com/docs/en/api/errors?sdk=http).

Each code below is the value of `error.details.error_code` in the response body.

- `user_profile_not_found` (HTTP status 400)

  The request depends on a user profile that does not exist in the organization or is no longer active. The request either names this user profile by ID, or names a resource, such as an External Key, that is bound to it.

- `sandbox_egress_restricted` (HTTP status 403)

  The request came from a Claude sandbox with restricted network access, which is not allowed to make this request. Send it from outside the sandbox, or from a sandbox with unrestricted network access.

## Example

```bash
curl https://api.anthropic.com/v1/organizations/external_keys \
    -H 'Content-Type: application/json' \
    -H 'anthropic-version: 2026-10-21' \
    -H "Authorization: Bearer $ANTHROPIC_API_KEY" \
    -d '{
          "provider_config": {
            "kms_arn": "arn:aws:kms:us-east-1:111122223333:key/abcd1234-5678-90ab-cdef-000011112222",
            "type": "aws"
          },
          "user_profile_id": "uprof_01SDCCSbTxrXDpWc1phhtcfK"
        }'
```

### Response (200)

```json
{
  "id": "ekey_01SDCCSbTxrXDpWc1phhtcfK",
  "attachment": {
    "type": "attached"
  },
  "created_at": "2024-10-30T23:58:27.427722Z",
  "display_name": "prod-us-key",
  "geo": "us",
  "provider_config": {
    "kms_arn": "arn:aws:kms:us-east-1:111122223333:key/abcd1234-5678-90ab-cdef-000011112222",
    "type": "aws",
    "region": "us-east-1",
    "role_arn": "arn:aws:iam::111122223333:role/anthropic-cmek"
  },
  "type": "external_key",
  "updated_at": "2024-10-30T23:58:27.427722Z",
  "user_profile_id": "uprof_01SDCCSbTxrXDpWc1phhtcfK"
}
```

## Example (Claude Platform on AWS)

```bash
curl https://aws-external-anthropic.$AWS_REGION.api.aws/v1/organizations/external_keys \
    -H 'Content-Type: application/json' \
    -H 'anthropic-version: 2026-10-21' \
    --aws-sigv4 "aws:amz:$AWS_REGION:aws-external-anthropic" \
    --user "$AWS_ACCESS_KEY_ID:$AWS_SECRET_ACCESS_KEY" \
    -H "x-amz-security-token: $AWS_SESSION_TOKEN" \
    -H "anthropic-workspace-id: $ANTHROPIC_AWS_WORKSPACE_ID" \
    -d '{
          "provider_config": {
            "kms_arn": "arn:aws:kms:us-east-1:111122223333:key/abcd1234-5678-90ab-cdef-000011112222",
            "type": "aws"
          },
          "user_profile_id": "uprof_01SDCCSbTxrXDpWc1phhtcfK"
        }'
```

## Example (Google Cloud, Anthropic managed)

```bash
curl https://claude.googleapis.com/v1/projects/$ANTHROPIC_GOOGLE_CLOUD_PROJECT/locations/global/claudeOrganization/invoke/v1/organizations/external_keys \
    -H 'Content-Type: application/json' \
    -H 'anthropic-version: 2026-10-21' \
    -H "Authorization: Bearer $(gcloud auth application-default print-access-token)" \
    -d '{
          "provider_config": {
            "kms_arn": "arn:aws:kms:us-east-1:111122223333:key/abcd1234-5678-90ab-cdef-000011112222",
            "type": "aws"
          },
          "user_profile_id": "uprof_01SDCCSbTxrXDpWc1phhtcfK"
        }'
```