---
title: Create External Storage
url: https://platform.claude.com/docs/en/api/beta/organization/external_storage/create
---

# Create External Storage

**POST** `/v1/organizations/external_storage`

Register a bucket in the organization's own cloud account. It is saved
as `pending_configuration` and verified when activated.

## Headers

- `"anthropic-version": optional string`

  The version of the Claude API you want to use.

  Read more about versioning and our version history [here](https://platform.claude.com/docs/en/api/versioning?sdk=http).

- `"anthropic-beta": array of AnthropicBeta`

  This endpoint is in beta: requests must send `efs-2026-10-01` in this header.

  - `string`

  - `"computer-use-2024-10-22"`

  - `"computer-use-2025-01-24"`

  - `"output-128k-2025-02-19"`

  - `"mcp-client-2025-04-04"`

  - `"mcp-client-2025-11-20"`

  - `"dev-full-thinking-2025-05-14"`

  - `"interleaved-thinking-2025-05-14"`

  - `"code-execution-2025-05-22"`

  - `"context-1m-2025-08-07"`

  - `"context-management-2025-06-27"`

  - `"model-context-window-exceeded-2025-08-26"`

  - `"fast-mode-2026-02-01"`

  - `"output-300k-2026-03-24"`

  - `"user-profiles-2026-03-24"`

  - `"user-profiles-2026-08-18"`

  - `"user-profiles-2026-09-04"`

  - `"advisor-tool-2026-03-01"`

  - `"managed-agents-2026-04-01"`

  - `"dreaming-2026-04-21"`

  - `"thinking-token-count-2026-05-13"`

  - `"server-side-fallback-2026-06-01"`

  - `"server-side-fallback-2026-07-01"`

  - `"fallback-credit-2026-06-01"`

  - `"fallback-credit-2026-07-01"`

  - `"agent-memory-2026-07-22"`

  - `"mid-conversation-tool-changes-2026-07-01"`

  - `"compact-2026-01-12"`

  - `"computer-use-2025-11-24"`

  - `"mcp-tunnels-2026-06-22"`

  - `"structured-outputs-2025-11-13"`

  - `"task-budgets-2026-03-13"`

  - `"thinking-display-updates-2026-08-18"`

  - `"mid-conversation-output-config-2026-07-01"`

  - `"thinking-binding-controls-2026-08-01"`

  - `"mid-conversation-system-clear-at-2026-08-21"`

  - `"compact-2026-09-04"`

  - `"inline-tools-2026-09-15"`

  - `"mcp-client-2026-09-15"`

  - `"ce-plugins-2026-09-01"`

  - `"spend-limit-reads-2026-09-26"`

  - `"telemetry-destinations-2026-08-11"`

  - `"webhooks-2026-10-07"`

  - `"admin-user-sign-out-2026-10-08"`

  - `"message-threads-2026-08-12"`

  - `"analytics-usage-cost-2026-08-24"`

  - `"experimental-claude-tag-2026-10-21"`

  - `"admin-ip-allowlist-2026-10-22"`

  - `"ce-claude-code-managed-settings-2026-10-06"`

  - `"ce-connectors-2026-09-16"`

  - `"ce-project-tags-2026-10-09"`

  - `"efs-2026-10-01"`

  - `"google-managed-data-controls-2026-09-01"`

  - `"mcp-client-2026-11-21"`

  - `"platform-efs-attestation-2026-11-05"`

  - `"resumption-2026-10-08"`

  - `"thinking-display-titles-2026-12-01"`

  - `"user-profiles-billing-2026-10-01"`

## Body parameters

- `provider_config: BetaAWSExternalStorageConfigParam or BetaGCPExternalStorageConfigParam`

  - `BetaAWSExternalStorageConfigParam object`

    An Amazon S3 bucket.

    - `type: "aws"`

    - `account_id: string`

      12-digit ID of the AWS account that owns the bucket.

    - `bucket_name: string`

      The bucket's name, without `s3://`: 3 to 63 lower-case letters, digits and hyphens, starting and ending with a letter or digit.

    - `region: string`

      The bucket's AWS region. Activating the storage fails if Anthropic can't use buckets in that region.

  - `BetaGCPExternalStorageConfigParam object`

    A Google Cloud Storage bucket.

    - `type: "gcp"`

    - `bucket_name: string`

      The bucket's name, without `gs://`: 3 to 63 lower-case letters, digits and hyphens, starting and ending with a letter or digit. It can't start with `goog` or contain `google`.

    - `project_number: string`

      Project number, not project ID, of the Google Cloud project that holds the bucket.

    - `region: string`

      The bucket's Google Cloud region, such as `us-east5`: one of the single regions that the setup guide lists. Dual-regions and multi-regions aren't supported.

- `display_name: optional string or null`

  Human-friendly display name.

  minLength: 1, maxLength: 255

- `user_profile_id: optional string or null`

  The user profile to bind the storage to. It can't be changed later. The storage can be attached only to Workspaces with this profile, and the bucket's setup must name the same ID.

## Returns

- `BetaExternalStorage object`

  A storage bucket in the organization's own cloud account. Anthropic writes
  inference data to it from each Workspace it is attached to.

  - `type: "external_storage"`

    default: external_storage

  - `id: string`

    The External Storage ID, which starts with `estrg_`. Through Claude Platform on AWS, storage whose `provider_config.type` is `aws` has its bucket ARN as its ID instead: `arn:<partition>:s3:::<bucket_name>`, where `<partition>` is the partition of the bucket's region.

  - `created_at: string`

    format: date-time

  - `display_name: string or null`

    Human-friendly display name. Null if none was set.

  - `provider_config: BetaAWSExternalStorageConfig or BetaGCPExternalStorageConfig`

    - `BetaAWSExternalStorageConfig object`

      An Amazon S3 bucket.

      - `type: "aws"`

        default: aws

      - `account_id: string`

        12-digit ID of the AWS account that owns the bucket.

      - `bucket_name: string`

        The bucket's name, without `s3://`.

      - `region: string`

        The bucket's AWS region.

    - `BetaGCPExternalStorageConfig object`

      A Google Cloud Storage bucket.

      - `type: "gcp"`

        default: gcp

      - `bucket_name: string`

        The bucket's name, without `gs://`.

      - `project_number: string`

        Number of the Google Cloud project that holds the bucket.

      - `region: string`

        The bucket's Google Cloud region.

  - `setup_template_version: string or null`

    The version of Anthropic's setup template whose IAM role names this storage was found to use at activation. Null if no version was recorded, as for storage not yet activated or not on S3.

  - `status: BetaPendingConfigurationExternalStorageStatus or BetaAvailableExternalStorageStatus or BetaActiveExternalStorageStatus or BetaDrainingExternalStorageStatus`

    - `BetaPendingConfigurationExternalStorageStatus object`

      The storage isn't verified yet.

      - `type: "pending_configuration"`

        default: pending_configuration

    - `BetaAvailableExternalStorageStatus object`

      The storage is verified, no Workspace has it attached, and Anthropic doesn't use
      the bucket.

      - `type: "available"`

        default: available

      - `healthy: boolean`

        Whether the bucket passed its latest recorded check. It can stay `true` after the bucket stops working, so don't use it for monitoring.

      - `last_checked_at: string`

        When the bucket's latest recorded check ran, in RFC 3339.

        format: date-time

    - `BetaActiveExternalStorageStatus object`

      At least one Workspace has the storage attached.

      - `type: "active"`

        default: active

      - `healthy: boolean`

        Whether the bucket passed its latest recorded check. It can stay `true` after the bucket stops working, so don't use it for monitoring.

      - `last_checked_at: string`

        When the bucket's latest recorded check ran, in RFC 3339.

        format: date-time

    - `BetaDrainingExternalStorageStatus object`

      No Workspace has the storage attached. A Workspace can attach it again, unless
      `removal_started` is true.

      - `type: "draining"`

        default: draining

      - `healthy: boolean`

        Whether the bucket passed its latest recorded check. It can stay `true` after the bucket stops working, so don't use it for monitoring.

      - `last_checked_at: string`

        When the bucket's latest recorded check ran, in RFC 3339.

        format: date-time

      - `removal_started: boolean`

        True once a delete has started removing this storage, which can't be undone. It then can't be attached, and another delete finishes the removal.

        default: false

  - `updated_at: string`

    format: date-time

  - `user_profile_id: string or null`

    The user profile the storage is bound to, or null.

## Errors

Any method can also return the general [HTTP errors](https://platform.claude.com/docs/en/api/errors?sdk=http).

Each code below is the value of `error.details.error_code` in the response body.

- `access_transparency_required` (HTTP status 400)

  The request needs Access Transparency, which is off, and can't turn it on. The error's `message` says what to do next.

- `grant_required` (HTTP status 400)

  Anthropic has not approved External Storage for the organization, for the Workspace or, for storage bound to a user profile, for that user profile. Contact your Anthropic account team.

- `organization_not_eligible` (HTTP status 400)

  The feature isn't offered to this organization. The error's `message` names the kind of organization or, when it names none, says to contact your Anthropic account team.

- `provider_not_allowed` (HTTP status 400)

  The request can't use External Storage on this cloud provider. The error's message says why.

- `unsupported_region` (HTTP status 400)

  `provider_config.region` is not a region where External Storage is available.

- `user_profile_not_found` (HTTP status 400)

  The request depends on a user profile that does not exist in the organization or is no longer active. The request either names this user profile by ID, or names a resource, such as an External Key, that is bound to it.

- `sandbox_egress_restricted` (HTTP status 403)

  The request came from a Claude sandbox with restricted network access, which is not allowed to make this request. Send it from outside the sandbox, or from a sandbox with unrestricted network access.

- `storage_already_registered` (HTTP status 409)

  The organization already has External Storage for this bucket that it has not deleted. List the organization's External Storage to find it.

- `authorization_check_unavailable` (HTTP status 503)

  One of the organization's approvals from Anthropic could not be read right now, so nothing was done. Retry, after the `Retry-After` delay if the response gives one.

## Example

```bash
curl https://api.anthropic.com/v1/organizations/external_storage \
    -H 'Content-Type: application/json' \
    -H 'anthropic-version: 2026-10-21' \
    -H 'anthropic-beta: efs-2026-10-01' \
    -H "Authorization: Bearer $ANTHROPIC_API_KEY" \
    -d '{
          "provider_config": {
            "account_id": "111122223333",
            "bucket_name": "acme-safety-retention",
            "region": "us-east-1",
            "type": "aws"
          },
          "user_profile_id": "uprof_01SDCCSbTxrXDpWc1phhtcfK"
        }'
```

### Response (200)

```json
{
  "id": "estrg_01SDCCSbTxrXDpWc1phhtcfK",
  "created_at": "2024-10-30T23:58:27.427722Z",
  "display_name": "display_name",
  "provider_config": {
    "account_id": "111122223333",
    "bucket_name": "acme-safety-retention",
    "region": "us-east-1",
    "type": "aws"
  },
  "setup_template_version": "2",
  "status": {
    "type": "pending_configuration"
  },
  "type": "external_storage",
  "updated_at": "2024-10-30T23:58:27.427722Z",
  "user_profile_id": "uprof_01SDCCSbTxrXDpWc1phhtcfK"
}
```

## Example (Claude Platform on AWS)

```bash
curl https://aws-external-anthropic.$AWS_REGION.api.aws/v1/organizations/external_storage \
    -H 'Content-Type: application/json' \
    -H 'anthropic-version: 2026-10-21' \
    -H 'anthropic-beta: efs-2026-10-01' \
    --aws-sigv4 "aws:amz:$AWS_REGION:aws-external-anthropic" \
    --user "$AWS_ACCESS_KEY_ID:$AWS_SECRET_ACCESS_KEY" \
    -H "x-amz-security-token: $AWS_SESSION_TOKEN" \
    -H "anthropic-workspace-id: $ANTHROPIC_AWS_WORKSPACE_ID" \
    -d '{
          "provider_config": {
            "account_id": "111122223333",
            "bucket_name": "acme-safety-retention",
            "region": "us-east-1",
            "type": "aws"
          },
          "user_profile_id": "uprof_01SDCCSbTxrXDpWc1phhtcfK"
        }'
```