---
title: Create Federation Issuer
url: https://platform.claude.com/docs/en/api/beta/organization/federation/issuers/create
---

# Create Federation Issuer

**POST** `/v1/organizations/federation_issuers`

**Requires an OAuth access token with the `org:admin` scope**, from `ant auth login --scope org:admin` or a workload identity federation rule; Admin API keys are not accepted. See [Manage WIF with the Admin API](https://platform.claude.com/docs/en/manage-claude/wif-admin-api?sdk=http).

Register an OIDC issuer that Anthropic will trust for workload identity
federation in your organization.

The `jwks` field controls how the issuer's signing keys are obtained and
takes one of three shapes selected by `type`: `discovery` (resolve keys
through OIDC discovery), `explicit_url` (fetch keys from a fixed JWKS
URL), or `inline` (provide a static key set). When `jwks.type` is
`discovery` and no `discovery_base` is set, the issuer URL must be
publicly reachable over HTTPS so Anthropic can fetch the discovery
document; for `explicit_url` and `inline` modes the issuer URL is only
matched as the JWT's `iss` claim and is not fetched.

## Headers

- `"anthropic-version": optional string`

  The version of the Claude API you want to use.

  Read more about versioning and our version history [here](https://platform.claude.com/docs/en/api/versioning?sdk=http).

- `"anthropic-beta": optional array of AnthropicBeta`

  Optional header to specify the beta version(s) you want to use.

  - `string`

  - `"computer-use-2024-10-22"`

  - `"computer-use-2025-01-24"`

  - `"output-128k-2025-02-19"`

  - `"mcp-client-2025-04-04"`

  - `"mcp-client-2025-11-20"`

  - `"dev-full-thinking-2025-05-14"`

  - `"interleaved-thinking-2025-05-14"`

  - `"code-execution-2025-05-22"`

  - `"context-1m-2025-08-07"`

  - `"context-management-2025-06-27"`

  - `"model-context-window-exceeded-2025-08-26"`

  - `"fast-mode-2026-02-01"`

  - `"output-300k-2026-03-24"`

  - `"user-profiles-2026-03-24"`

  - `"user-profiles-2026-08-18"`

  - `"user-profiles-2026-09-04"`

  - `"advisor-tool-2026-03-01"`

  - `"managed-agents-2026-04-01"`

  - `"dreaming-2026-04-21"`

  - `"thinking-token-count-2026-05-13"`

  - `"server-side-fallback-2026-06-01"`

  - `"server-side-fallback-2026-07-01"`

  - `"fallback-credit-2026-06-01"`

  - `"fallback-credit-2026-07-01"`

  - `"agent-memory-2026-07-22"`

  - `"mid-conversation-tool-changes-2026-07-01"`

  - `"compact-2026-01-12"`

  - `"computer-use-2025-11-24"`

  - `"mcp-tunnels-2026-06-22"`

  - `"structured-outputs-2025-11-13"`

  - `"task-budgets-2026-03-13"`

  - `"thinking-display-updates-2026-08-18"`

  - `"mid-conversation-output-config-2026-07-01"`

  - `"thinking-binding-controls-2026-08-01"`

  - `"mid-conversation-system-clear-at-2026-08-21"`

  - `"compact-2026-09-04"`

  - `"inline-tools-2026-09-15"`

  - `"mcp-client-2026-09-15"`

  - `"ce-plugins-2026-09-01"`

  - `"spend-limit-reads-2026-09-26"`

  - `"telemetry-destinations-2026-08-11"`

  - `"webhooks-2026-10-07"`

  - `"admin-user-sign-out-2026-10-08"`

  - `"message-threads-2026-08-12"`

  - `"analytics-usage-cost-2026-08-24"`

  - `"experimental-claude-tag-2026-10-21"`

  - `"admin-ip-allowlist-2026-10-22"`

  - `"ce-claude-code-managed-settings-2026-10-06"`

  - `"ce-connectors-2026-09-16"`

  - `"ce-project-tags-2026-10-09"`

  - `"efs-2026-10-01"`

  - `"google-managed-data-controls-2026-09-01"`

  - `"mcp-client-2026-11-21"`

  - `"platform-efs-attestation-2026-11-05"`

  - `"resumption-2026-10-08"`

  - `"thinking-display-titles-2026-12-01"`

  - `"user-profiles-billing-2026-10-01"`

## Body parameters

- `issuer_url: string`

  The `iss` claim value to match against.

  minLength: 1

- `name: string`

  Slug identifier (lowercase, digits, hyphens). Unique within the organization; a duplicate name returns 409.

  minLength: 1, maxLength: 255

- `check_jti: optional boolean or null`

  Whether the jwt-bearer exchange enforces JTI single-use (replay protection) for tokens from this issuer. Defaults to true. Applies only to assertions carrying a `jti` claim; tokens without one are accepted without single-use enforcement.

- `jwks: optional BetaJWKSDiscovery or BetaJWKSExplicitURL or BetaJWKSInline`

  How signing keys are obtained. Defaults to OIDC discovery.

  - `BetaJWKSDiscovery object`

    JWKS via the issuer's OIDC discovery document.

    - `type: "discovery"`

    - `ca_cert_pem: optional string or null`

      Optional custom CA (PEM) for TLS verification of the JWKS fetch.

      maxLength: 8192

    - `discovery_base: optional string or null`

      Set when the discovery URL differs from `issuer_url`.

  - `BetaJWKSExplicitURL object`

    JWKS fetched from a fixed endpoint.

    - `type: "explicit_url"`

    - `url: string`

      JWKS endpoint.

      minLength: 1

    - `ca_cert_pem: optional string or null`

      Optional custom CA (PEM) for TLS verification of the JWKS fetch.

      maxLength: 8192

  - `BetaJWKSInline object`

    JWKS supplied directly; no network fetch.

    - `type: "inline"`

    - `keys: array of map[unknown]`

      Inline JWK objects.

      minItems: 1

- `max_jwt_lifetime_seconds: optional number or null`

  Maximum allowed iat→exp spread for assertions from this issuer (1-176400 seconds, i.e. up to 49h). Defaults to 3600 (1h). Assertions must carry both `iat` and `exp`; a missing `iat` is rejected.

  minimum: 1, maximum: 176400

## Returns

- `BetaFederationIssuer object`

  Registered external OIDC identity provider.

  Records an external IdP the organization trusts for the RFC 7523
  jwt-bearer grant. The `issuer_url` must match the JWT `iss` claim exactly.

  - `type: "federation_issuer"`

    default: federation_issuer

  - `id: string`

    Tagged ID of the federation issuer.

  - `archived_at: string or null`

    If set, all rules referencing this issuer reject token exchange.

    format: date-time

  - `archived_by_actor_id: string or null`

    Tagged ID (`user_`/`svac_`) of the actor that archived this issuer.

  - `check_jti: boolean`

    Whether the jwt-bearer exchange enforces JTI single-use (replay protection) for tokens from this issuer. Applies only to assertions carrying a `jti` claim; tokens without one are accepted without single-use enforcement.

  - `created_at: string`

    When this issuer was created.

    format: date-time

  - `created_by_actor_id: string or null`

    Tagged ID (`user_`/`svac_`) of the actor that created this issuer.

  - `issuer_url: string`

    The `iss` claim value. Incoming JWTs must match exactly.

  - `jwks: BetaJWKSDiscovery or BetaJWKSExplicitURL or BetaJWKSInline`

    How signing keys are obtained for signature verification.

    - `BetaJWKSDiscovery object`

      JWKS via the issuer's OIDC discovery document.

      - `type: "discovery"`

      - `ca_cert_pem: optional string or null`

        Optional custom CA (PEM) for TLS verification of the JWKS fetch.

        maxLength: 8192

      - `discovery_base: optional string or null`

        Set when the discovery URL differs from `issuer_url`.

    - `BetaJWKSExplicitURL object`

      JWKS fetched from a fixed endpoint.

      - `type: "explicit_url"`

      - `url: string`

        JWKS endpoint.

        minLength: 1

      - `ca_cert_pem: optional string or null`

        Optional custom CA (PEM) for TLS verification of the JWKS fetch.

        maxLength: 8192

    - `BetaJWKSInline object`

      JWKS supplied directly; no network fetch.

      - `type: "inline"`

      - `keys: array of map[unknown]`

        Inline JWK objects.

        minItems: 1

  - `jwks_polling_disabled_at: string or null`

    If set, Anthropic's JWKS poller has paused polling for this issuer after repeated fetch failures. Re-enable by sending `jwks_polling_disabled: false` via the issuer update endpoint (POST) once the upstream JWKS endpoint is fixed. You may need a Console session for this if the issuer backs a rule with any scope other than `workspace:developer` or `workspace:inference`. See [Permissions and constraints](https://platform.claude.com/docs/en/manage-claude/wif-admin-api?sdk=http#permissions-and-constraints).

    format: date-time

  - `max_jwt_lifetime_seconds: number`

    Maximum allowed iat→exp spread for assertions from this issuer (1-176400 seconds, i.e. up to 49h). Assertions must carry both `iat` and `exp`; a missing `iat` is rejected.

  - `name: string`

    Admin-chosen slug identifier.

  - `poll_status: BetaFederationIssuerPollStatus or null`

    Live state of Anthropic's JWKS polling for this issuer. Populated on both single-issuer retrieval and list responses, including archived issuers. Typically null for inline-key issuers (no polling), or when poll status is temporarily unavailable or polling has not started yet.

    - `consecutive_failures: number`

      Consecutive fetch failures since the last success.

    - `last_fetched_at: string or null`

      When the last successful fetch completed.

      format: date-time

    - `next_poll_at: string or null`

      When the next fetch is scheduled. Null if paused.

      format: date-time

  - `updated_at: string`

    When this issuer was last updated.

    format: date-time

  - `updated_by_actor_id: string or null`

    Tagged ID (`user_`/`svac_`) of the actor that last updated this issuer.

## Errors

Any method can also return the general [HTTP errors](https://platform.claude.com/docs/en/api/errors?sdk=http).

Each code below is the value of `error.details.error_code` in the response body.

- `sandbox_egress_restricted` (HTTP status 403)

  The request came from a Claude sandbox with restricted network access, which is not allowed to make this request. Send it from outside the sandbox, or from a sandbox with unrestricted network access.

## Example

```bash
curl https://api.anthropic.com/v1/organizations/federation_issuers \
    -H 'Content-Type: application/json' \
    -H 'anthropic-version: 2026-10-21' \
    -H "Authorization: Bearer $ANTHROPIC_API_KEY" \
    -d '{
          "issuer_url": "https://token.actions.githubusercontent.com",
          "name": "github-actions"
        }'
```

### Response (200)

```json
{
  "id": "fdis_01SDCCSbTxrXDpWc1phhtcfK",
  "archived_at": "2019-12-27T18:11:19.117Z",
  "archived_by_actor_id": "archived_by_actor_id",
  "check_jti": true,
  "created_at": "2024-10-30T23:58:27.427722Z",
  "created_by_actor_id": "created_by_actor_id",
  "issuer_url": "https://token.actions.githubusercontent.com",
  "jwks": {
    "type": "discovery",
    "ca_cert_pem": "ca_cert_pem",
    "discovery_base": "discovery_base"
  },
  "jwks_polling_disabled_at": "2019-12-27T18:11:19.117Z",
  "max_jwt_lifetime_seconds": 0,
  "name": "github-actions",
  "poll_status": {
    "consecutive_failures": 0,
    "last_fetched_at": "2019-12-27T18:11:19.117Z",
    "next_poll_at": "2019-12-27T18:11:19.117Z"
  },
  "type": "federation_issuer",
  "updated_at": "2024-10-30T23:58:27.427722Z",
  "updated_by_actor_id": "updated_by_actor_id"
}
```