---
title: Create Federation Rule
url: https://platform.claude.com/docs/en/api/beta/organization/federation/rules/create
---

# Create Federation Rule

**POST** `/v1/organizations/federation_rules`

**Requires an OAuth access token with the `org:admin` scope**, from `ant auth login --scope org:admin` or a workload identity federation rule; Admin API keys are not accepted. See [Manage WIF with the Admin API](https://platform.claude.com/docs/en/manage-claude/wif-admin-api?sdk=http).

Create a federation rule owned by your organization.

The referenced issuer and the target service account must already exist
in the same organization; invalid references are rejected with a 400
error. The workspace reference is validated. Membership is not checked
at rule creation: token exchange resolves a single enabled workspace per
call and is rejected unless the target service account is a member of
that workspace (it is implicitly a member of the default workspace).
Rules on well-known shared issuers (GitHub Actions, GitLab, Buildkite,
Terraform Cloud, Google) must constrain tenant identity via an
identity-bearing claim, a tenant-pinning subject prefix (such as
`repo:YOUR_ORG/...`), or a CEL condition referencing one of those
identity claims (e.g. `claims.repository_owner`). With an OAuth token, you can
manage rules whose `oauth_scope` is `workspace:developer` or
`workspace:inference`. For other scopes, you may need a Console session. See
[Permissions and
constraints](https://platform.claude.com/docs/en/manage-claude/wif-admin-api?sdk=http#permissions-and-constraints).

## Headers

- `"anthropic-version": optional string`

  The version of the Claude API you want to use.

  Read more about versioning and our version history [here](https://platform.claude.com/docs/en/api/versioning?sdk=http).

- `"anthropic-beta": optional array of AnthropicBeta`

  Optional header to specify the beta version(s) you want to use.

  - `string`

  - `"computer-use-2024-10-22"`

  - `"computer-use-2025-01-24"`

  - `"output-128k-2025-02-19"`

  - `"mcp-client-2025-04-04"`

  - `"mcp-client-2025-11-20"`

  - `"dev-full-thinking-2025-05-14"`

  - `"interleaved-thinking-2025-05-14"`

  - `"code-execution-2025-05-22"`

  - `"context-1m-2025-08-07"`

  - `"context-management-2025-06-27"`

  - `"model-context-window-exceeded-2025-08-26"`

  - `"fast-mode-2026-02-01"`

  - `"output-300k-2026-03-24"`

  - `"user-profiles-2026-03-24"`

  - `"user-profiles-2026-08-18"`

  - `"user-profiles-2026-09-04"`

  - `"advisor-tool-2026-03-01"`

  - `"managed-agents-2026-04-01"`

  - `"dreaming-2026-04-21"`

  - `"thinking-token-count-2026-05-13"`

  - `"server-side-fallback-2026-06-01"`

  - `"server-side-fallback-2026-07-01"`

  - `"fallback-credit-2026-06-01"`

  - `"fallback-credit-2026-07-01"`

  - `"agent-memory-2026-07-22"`

  - `"mid-conversation-tool-changes-2026-07-01"`

  - `"compact-2026-01-12"`

  - `"computer-use-2025-11-24"`

  - `"mcp-tunnels-2026-06-22"`

  - `"structured-outputs-2025-11-13"`

  - `"task-budgets-2026-03-13"`

  - `"thinking-display-updates-2026-08-18"`

  - `"mid-conversation-output-config-2026-07-01"`

  - `"thinking-binding-controls-2026-08-01"`

  - `"mid-conversation-system-clear-at-2026-08-21"`

  - `"compact-2026-09-04"`

  - `"inline-tools-2026-09-15"`

  - `"mcp-client-2026-09-15"`

  - `"ce-plugins-2026-09-01"`

  - `"spend-limit-reads-2026-09-26"`

  - `"telemetry-destinations-2026-08-11"`

  - `"webhooks-2026-10-07"`

  - `"admin-user-sign-out-2026-10-08"`

  - `"message-threads-2026-08-12"`

  - `"analytics-usage-cost-2026-08-24"`

  - `"experimental-claude-tag-2026-10-21"`

  - `"admin-ip-allowlist-2026-10-22"`

  - `"ce-claude-code-managed-settings-2026-10-06"`

  - `"ce-connectors-2026-09-16"`

  - `"ce-project-tags-2026-10-09"`

  - `"efs-2026-10-01"`

  - `"google-managed-data-controls-2026-09-01"`

  - `"mcp-client-2026-11-21"`

  - `"platform-efs-attestation-2026-11-05"`

  - `"resumption-2026-10-08"`

  - `"thinking-display-titles-2026-12-01"`

  - `"user-profiles-billing-2026-10-01"`

## Body parameters

- `issuer_id: string`

  Tagged ID of the federation issuer.

- `match: BetaFederationRuleMatch`

  Conditions the verified JWT must satisfy for this rule to apply. At least one of `subject_prefix` (other than a wildcard-only value like `*`), `claims`, or `condition` is required; `audience` alone is not sufficient, and neither is an `iss` entry in `claims` that equals the issuer's own `issuer_url`.

  - `audience: optional string or null`

    Exact match against the `aud` claim (any element if array). When omitted, the JWT's `aud` must still equal Anthropic's expected audience for the issuer; setting this field overrides that default.

    maxLength: 1024

  - `claims: optional map[string] or null`

    Exact-match `{claim: value}` pairs against top-level claims. Only string-valued claims can be matched; use `condition` for non-string claims.

  - `condition: optional string or null`

    CEL expression over claims for logic the structural fields can't express. Must evaluate to a boolean and may reference only the `claims` variable; a constant-true expression (such as `true`) is rejected with 400.

    maxLength: 4096

  - `subject_prefix: optional string or null`

    Match the verified JWT `sub` claim. Exact match unless the value ends with `*`, in which case it is a prefix match. Example: `repo:my-org/my-repo:ref:refs/heads/main`.

    maxLength: 1024

- `name: string`

  Slug identifier (lowercase, digits, hyphens). Unique within the organization; a duplicate name returns 409.

  minLength: 1, maxLength: 255

- `oauth_scope: string`

  Space-separated OAuth scopes. With an OAuth token, you can set `workspace:developer` or `workspace:inference`. To set other scopes, such as `org:admin`, you may need a Console session. See [Permissions and constraints](https://platform.claude.com/docs/en/manage-claude/wif-admin-api?sdk=http#permissions-and-constraints).

  minLength: 1

- `target: BetaServiceAccountTarget`

  Identity that tokens minted via this rule act as. Currently always a `service_account` target.

  - `type: "service_account"`

  - `service_account_id: string`

    Tagged ID of the service account to mint tokens for.

  - `service_account_name: optional string or null`

    Service account's display name at read time. Ignored on writes.

- `applies_to_all_workspaces: optional boolean`

  When true, enable this rule for every workspace in the org (including workspaces created later).

- `attributes: optional map[string] or null`

  CEL expressions `{name: expr}` extracting named values from claims. Not yet supported; any non-empty value is rejected with 400.

- `description: optional string or null`

  Optional free-text description.

  maxLength: 2000

- `token_lifetime_seconds: optional number`

  Lifetime in seconds for access tokens minted via this rule (60-86400). Defaults to 3600 (1h). Minted tokens are capped at `max(60, min(this value, 2 × remaining assertion validity))` seconds.

  minimum: 60, maximum: 86400

- `workspace_id: optional string or null`

  Tagged ID of the workspace to enable this rule for. Required unless `applies_to_all_workspaces` is true. Additional workspaces can be added via the `/federation_rules/{federation_rule_id}/workspaces` sub-resource.

## Returns

- `BetaFederationRule object`

  Authorization rule binding an external OIDC identity to Anthropic.

  Evaluates the match conditions and mints an OAuth access token for the
  resolved target, scoped to a single workspace where the rule is enabled
  (chosen by the caller at exchange time when the rule is enabled for more
  than one). For rules enabled via `workspace_ids` or
  `applies_to_all_workspaces`, the target service account must be a member
  of that workspace (it is implicitly a member of the default workspace);
  rules carrying only the legacy `workspace_id` binding do not enforce
  this.

  - `type: "federation_rule"`

    default: federation_rule

  - `id: string`

    Tagged ID of the federation rule.

  - `applies_to_all_workspaces: boolean`

    When true, this rule is enabled for every workspace in the org (including ones created after the rule). `workspace_ids` is ignored at exchange time.

  - `archived_at: string or null`

    If set, this rule is archived and rejects token exchange.

    format: date-time

  - `archived_by_actor_id: string or null`

    Tagged ID (`user_`/`svac_`) of the actor that archived this rule.

  - `attributes: map[string] or null`

    CEL expressions extracting named values from claims. Not yet supported; always null.

  - `created_at: string`

    When this rule was created.

    format: date-time

  - `created_by_actor_id: string or null`

    Tagged ID (`user_`/`svac_`) of the actor that created this rule.

  - `description: string or null`

    Optional free-text description.

  - `issuer_id: string`

    Tagged ID of the issuer whose tokens this rule accepts.

  - `issuer_name: string or null`

    Issuer's display name at read time.

  - `match: BetaFederationRuleMatch`

    Conditions the verified JWT must satisfy for this rule to apply. All populated matcher fields must pass.

    - `audience: optional string or null`

      Exact match against the `aud` claim (any element if array). When omitted, the JWT's `aud` must still equal Anthropic's expected audience for the issuer; setting this field overrides that default.

      maxLength: 1024

    - `claims: optional map[string] or null`

      Exact-match `{claim: value}` pairs against top-level claims. Only string-valued claims can be matched; use `condition` for non-string claims.

    - `condition: optional string or null`

      CEL expression over claims for logic the structural fields can't express. Must evaluate to a boolean and may reference only the `claims` variable; a constant-true expression (such as `true`) is rejected with 400.

      maxLength: 4096

    - `subject_prefix: optional string or null`

      Match the verified JWT `sub` claim. Exact match unless the value ends with `*`, in which case it is a prefix match. Example: `repo:my-org/my-repo:ref:refs/heads/main`.

      maxLength: 1024

  - `name: string`

    Admin-chosen slug identifier.

  - `oauth_scope: string`

    Space-separated OAuth scopes granted on the minted token.

  - `target: BetaServiceAccountTarget`

    What this rule targets. Check `type` before reading the other fields. Tokens minted via a rule whose target `type` is `service_account` act as that service account.

    - `type: "service_account"`

    - `service_account_id: string`

      Tagged ID of the service account to mint tokens for.

    - `service_account_name: optional string or null`

      Service account's display name at read time. Ignored on writes.

  - `token_lifetime_seconds: number`

    Lifetime in seconds of access tokens minted via this rule. Minted tokens are capped at `max(60, min(this value, 2 × remaining assertion validity))` seconds.

  - `updated_at: string`

    When this rule was last updated.

    format: date-time

  - `updated_by_actor_id: string or null`

    Tagged ID (`user_`/`svac_`) of the actor that last updated this rule.

  - `workspace_id: string or null`

    Legacy single-workspace binding. Prefer `workspace_ids` and the `/federation_rules/{federation_rule_id}/workspaces` sub-resource for managing workspace enablement.

  - `workspace_ids: array of string`

    Tagged IDs of the workspaces this rule is enabled for. May be empty for older rules that only carry the legacy `workspace_id` binding. Ignored at exchange time when `applies_to_all_workspaces` is true (the list may still be non-empty).

## Errors

Any method can also return the general [HTTP errors](https://platform.claude.com/docs/en/api/errors?sdk=http).

Each code below is the value of `error.details.error_code` in the response body.

- `sandbox_egress_restricted` (HTTP status 403)

  The request came from a Claude sandbox with restricted network access, which is not allowed to make this request. Send it from outside the sandbox, or from a sandbox with unrestricted network access.

## Example

```bash
curl https://api.anthropic.com/v1/organizations/federation_rules \
    -H 'Content-Type: application/json' \
    -H 'anthropic-version: 2026-10-21' \
    -H "Authorization: Bearer $ANTHROPIC_API_KEY" \
    -d '{
          "issuer_id": "fdis_01SDCCSbTxrXDpWc1phhtcfK",
          "match": {
            "claims": {
              "event_name": "push",
              "ref": "refs/heads/main",
              "repository_id": "123456789",
              "repository_owner_id": "987654321"
            }
          },
          "name": "prod-deploy-pipeline",
          "oauth_scope": "workspace:developer",
          "target": {
            "service_account_id": "svac_01SDCCSbTxrXDpWc1phhtcfK",
            "type": "service_account"
          },
          "workspace_id": "wrkspc_01AbCdEfGhJkLmNpQrStUvWx"
        }'
```

### Response (200)

```json
{
  "id": "fdrl_01SDCCSbTxrXDpWc1phhtcfK",
  "applies_to_all_workspaces": true,
  "archived_at": "2019-12-27T18:11:19.117Z",
  "archived_by_actor_id": "archived_by_actor_id",
  "attributes": {
    "foo": "string"
  },
  "created_at": "2024-10-30T23:58:27.427722Z",
  "created_by_actor_id": "created_by_actor_id",
  "description": "description",
  "issuer_id": "issuer_id",
  "issuer_name": "issuer_name",
  "match": {
    "audience": "audience",
    "claims": {
      "foo": "string"
    },
    "condition": "condition",
    "subject_prefix": "subject_prefix"
  },
  "name": "prod-deploy-pipeline",
  "oauth_scope": "oauth_scope",
  "target": {
    "service_account_id": "svac_01SDCCSbTxrXDpWc1phhtcfK",
    "type": "service_account",
    "service_account_name": "service_account_name"
  },
  "token_lifetime_seconds": 0,
  "type": "federation_rule",
  "updated_at": "2024-10-30T23:58:27.427722Z",
  "updated_by_actor_id": "updated_by_actor_id",
  "workspace_id": "workspace_id",
  "workspace_ids": [
    "string"
  ]
}
```