---
title: Create Invite
url: https://platform.claude.com/docs/en/api/beta/organization/invites/create
---

# Create Invite

**POST** `/v1/organizations/invites`

Invite a user to join the organization by email.

On plans that draw members from a finite pool of purchased seats, the invite automatically consumes a seat from the lowest tier with availability; there is no seat-tier parameter. When no seat is free the request fails with a 400 error rather than purchasing a seat.

## Headers

- `"anthropic-version": optional string`

  The version of the Claude API you want to use.

  Read more about versioning and our version history [here](https://platform.claude.com/docs/en/api/versioning?sdk=http).

## Body parameters

- `email: string`

  Email of the User.

  format: email

- `role: "billing" or "claude_code_user" or "developer" or 2 more`

  Role for the invited User.

  The accepted values depend on the organization type. Console and API organizations accept `user`, `developer`, `billing`, and `claude_code_user`; `admin` cannot be assigned through the API. Claude Enterprise organizations accept `user` and `managed`; inviting with the `managed` role requires the `write:rbac_groups` scope in addition to `write:members`.

  - `"billing"`

  - `"claude_code_user"`

  - `"developer"`

  - `"managed"`

  - `"user"`

- `rbac_group_ids: optional array of string`

  RBAC group IDs to assign to the User when the Invite is accepted. A non-empty array is accepted only for a Claude Enterprise organization with RBAC groups, and requires the key to carry the `write:rbac_groups` scope.

  maxItems: 100

## Returns

- `BetaOrganizationInvite object`

  - `type: "invite"`

    Object type.

    For Invites, this is always `"invite"`.

    default: invite

  - `id: string`

    ID of the Invite.

  - `accepted_at: string or null`

    RFC 3339 datetime string indicating when the Invite was accepted, or null.

    format: date-time

  - `created_by: BetaOrganizationInviteActor or null`

    Who sent the Invite: a User, a service account, an API key or Anthropic. Null if the sender isn't recorded.

    - `BetaOrganizationInviteUserActor object`

      - `type: "user_actor"`

        Actor type. Always `"user_actor"` for a User.

        default: user_actor

      - `user_id: string`

        ID of the User who sent the Invite.

    - `BetaOrganizationInviteServiceAccountActor object`

      - `type: "service_account_actor"`

        Actor type. Always `"service_account_actor"` for a service account.

        default: service_account_actor

      - `service_account_id: string`

        ID of the service account that sent the Invite.

    - `BetaOrganizationInviteAdminAPIKeyActor object`

      - `type: "admin_api_key_actor"`

        Actor type. Always `"admin_api_key_actor"` for an Admin API key.

        default: admin_api_key_actor

      - `admin_api_key_id: string`

        ID of the Admin API key that sent the Invite.

    - `BetaOrganizationInviteAPIActor object`

      - `type: "api_actor"`

        Actor type. Always `"api_actor"` for an API key.

        default: api_actor

      - `api_key_id: string`

        ID of the API key that sent the Invite.

    - `BetaOrganizationInviteAnthropicActor object`

      - `type: "anthropic_actor"`

        Actor type. Always `"anthropic_actor"` for Anthropic staff.

        default: anthropic_actor

      - `email_address: unknown or null`

        Always null. Anthropic staff aren't named.

  - `email: string`

    Email of the User being invited.

  - `expires_at: string`

    RFC 3339 datetime string indicating when the Invite expires.

    format: date-time

  - `invited_at: string`

    RFC 3339 datetime string indicating when the Invite was created.

    format: date-time

  - `rbac_group_ids: array of string`

    RBAC group IDs recorded on the Invite (Claude Enterprise organizations), to be assigned to the User when the Invite is accepted. `[]` when none.

  - `role: BetaOrganizationRole`

    Organization role of the User.

    - `"admin"`

    - `"billing"`

    - `"claude_code_user"`

    - `"developer"`

    - `"managed"`

    - `"membership_admin"`

    - `"owner"`

    - `"primary_owner"`

    - `"user"`

  - `status: "accepted" or "deleted" or "expired" or "pending"`

    Status of the Invite.

    - `"accepted"`

    - `"deleted"`

    - `"expired"`

    - `"pending"`

## Errors

Any method can also return the general [HTTP errors](https://platform.claude.com/docs/en/api/errors?sdk=http).

Each code below is the value of `error.details.error_code` in the response body.

- `already_member` (HTTP status 400)

  The email address already belongs to a user in the organization. The message names the user.

- `cannot_invite_emails_with_unverified_domains` (HTTP status 400)

  The email address's domain is not one of the verified domains of the organization's parent organization.

- `email_domain_not_allowed` (HTTP status 400)

  The organization restricts invites to an allowed list of email domains, and the list is empty or does not include the email address's domain.

- `invite_already_exists` (HTTP status 400)

  A pending invite already exists for the email address. The message names the invite.

- `org_member_limit_exceeded` (HTTP status 400)

  The organization has reached the member limit that Anthropic set for it. Pending invites count toward the limit.

- `rbac_group_grants_owner_access` (HTTP status 400)

  A role attached to an RBAC Group in the request grants owner access, so this API does not add members to that group (directly or through an invite), remove its members, or delete it. Make the change in the organization's admin settings in Claude.

- `rbac_group_owner_access_unconfirmed` (HTTP status 400)

  The API could not finish checking whether an RBAC Group in the request grants owner access, so it made no change. Retrying the same request will not help. Make the change in the organization's admin settings in Claude.

- `sandbox_egress_restricted` (HTTP status 403)

  The request came from a Claude sandbox with restricted network access, which is not allowed to make this request. Send it from outside the sandbox, or from a sandbox with unrestricted network access.

## Example

```bash
curl https://api.anthropic.com/v1/organizations/invites \
    -H 'Content-Type: application/json' \
    -H 'anthropic-version: 2026-10-21' \
    -H "Authorization: Bearer $ANTHROPIC_API_KEY" \
    -d '{
          "email": "user@example.com",
          "role": "user"
        }'
```

### Response (200)

```json
{
  "id": "invite_015gWxCN9Hfg2QhZwTK7Mdeu",
  "accepted_at": "2019-12-27T18:11:19.117Z",
  "created_by": {
    "type": "user_actor",
    "user_id": "user_01WxYzAbCdEfGhJkMnPqRsTu"
  },
  "email": "user@example.com",
  "expires_at": "2024-11-20T23:58:27.427722Z",
  "invited_at": "2024-10-30T23:58:27.427722Z",
  "rbac_group_ids": [
    "string"
  ],
  "role": "admin",
  "status": "pending",
  "type": "invite"
}
```