---
title: Create Organization Webhook Endpoint
url: https://platform.claude.com/docs/en/api/beta/organization/webhooks/create
---

# Create Organization Webhook Endpoint

**POST** `/v1/organizations/webhooks`

Create an organization webhook endpoint.

An organization webhook endpoint belongs to the organization rather than to one of its workspaces. An organization can have at most 32 organization
webhook endpoints, enabled or disabled.

The response includes the endpoint's signing secret. No read returns it, so store
it when you receive it.

Every request must include the beta header `anthropic-beta: webhooks-2026-10-07`. A request without it returns `404`, exactly as if this API did not exist. Anthropic turns organization webhook endpoints on for each organization; until yours is on, requests also return `404`. Organization webhook endpoints are in beta and are not available to organizations with HIPAA readiness enabled.

## Headers

- `"anthropic-version": optional string`

  The version of the Claude API you want to use.

  Read more about versioning and our version history [here](https://platform.claude.com/docs/en/api/versioning?sdk=http).

- `"anthropic-beta": array of AnthropicBeta`

  This endpoint is in beta: requests must send `webhooks-2026-10-07` in this header.

  - `string`

  - `"computer-use-2024-10-22"`

  - `"computer-use-2025-01-24"`

  - `"output-128k-2025-02-19"`

  - `"mcp-client-2025-04-04"`

  - `"mcp-client-2025-11-20"`

  - `"dev-full-thinking-2025-05-14"`

  - `"interleaved-thinking-2025-05-14"`

  - `"code-execution-2025-05-22"`

  - `"context-1m-2025-08-07"`

  - `"context-management-2025-06-27"`

  - `"model-context-window-exceeded-2025-08-26"`

  - `"fast-mode-2026-02-01"`

  - `"output-300k-2026-03-24"`

  - `"user-profiles-2026-03-24"`

  - `"user-profiles-2026-08-18"`

  - `"user-profiles-2026-09-04"`

  - `"advisor-tool-2026-03-01"`

  - `"managed-agents-2026-04-01"`

  - `"dreaming-2026-04-21"`

  - `"thinking-token-count-2026-05-13"`

  - `"server-side-fallback-2026-06-01"`

  - `"server-side-fallback-2026-07-01"`

  - `"fallback-credit-2026-06-01"`

  - `"fallback-credit-2026-07-01"`

  - `"agent-memory-2026-07-22"`

  - `"mid-conversation-tool-changes-2026-07-01"`

  - `"compact-2026-01-12"`

  - `"computer-use-2025-11-24"`

  - `"mcp-tunnels-2026-06-22"`

  - `"structured-outputs-2025-11-13"`

  - `"task-budgets-2026-03-13"`

  - `"thinking-display-updates-2026-08-18"`

  - `"mid-conversation-output-config-2026-07-01"`

  - `"thinking-binding-controls-2026-08-01"`

  - `"mid-conversation-system-clear-at-2026-08-21"`

  - `"compact-2026-09-04"`

  - `"inline-tools-2026-09-15"`

  - `"mcp-client-2026-09-15"`

  - `"ce-plugins-2026-09-01"`

  - `"spend-limit-reads-2026-09-26"`

  - `"telemetry-destinations-2026-08-11"`

  - `"webhooks-2026-10-07"`

  - `"admin-user-sign-out-2026-10-08"`

  - `"message-threads-2026-08-12"`

  - `"analytics-usage-cost-2026-08-24"`

  - `"experimental-claude-tag-2026-10-21"`

  - `"admin-ip-allowlist-2026-10-22"`

  - `"ce-claude-code-managed-settings-2026-10-06"`

  - `"ce-connectors-2026-09-16"`

  - `"ce-project-tags-2026-10-09"`

  - `"efs-2026-10-01"`

  - `"google-managed-data-controls-2026-09-01"`

  - `"mcp-client-2026-11-21"`

  - `"platform-efs-attestation-2026-11-05"`

  - `"resumption-2026-10-08"`

  - `"thinking-display-titles-2026-12-01"`

  - `"user-profiles-billing-2026-10-01"`

## Body parameters

- `enabled_events: array of "external_key.failed" or "external_key.recovered" or "external_storage.failed" or 4 more`

  The event types to deliver to the endpoint. Must list at least one.

  - `"external_key.failed"`

  - `"external_key.recovered"`

  - `"external_storage.failed"`

  - `"external_storage.recovered"`

  - `"user_profile.enforcement_action_opened"`

  - `"user_profile.enforcement_action_resolved"`

  - `"user_profile.program_status_updated"`

- `url: string`

  The HTTPS URL that deliveries are sent to.

  minLength: 1

- `description: optional string`

  Notes about the endpoint.

- `name: optional string`

  A short label for the endpoint.

## Returns

- `BetaNewOrganizationWebhookEndpoint object`

  A new organization webhook endpoint, with its signing secret.

  - `id: string`

    ID of the webhook endpoint.

  - `created_at: string`

    When the endpoint was created, in RFC 3339 format.

    format: date-time

  - `description: string`

    Notes about the endpoint. An empty string when none were given.

  - `disabled_reason: string`

    Why Anthropic disabled the endpoint automatically. An empty string when the endpoint is enabled, or when you disabled it.

  - `enabled_events: array of "external_key.failed" or "external_key.recovered" or "external_storage.failed" or 4 more`

    The event types delivered to the endpoint.

    - `"external_key.failed"`

    - `"external_key.recovered"`

    - `"external_storage.failed"`

    - `"external_storage.recovered"`

    - `"user_profile.enforcement_action_opened"`

    - `"user_profile.enforcement_action_resolved"`

    - `"user_profile.program_status_updated"`

  - `name: string`

    A short label for the endpoint. An empty string when none was given.

  - `signing_secret: string`

    The secret Anthropic signs deliveries to the endpoint with (prefix `whsec_`). No other response returns it, so store it now. To replace it, regenerate the signing secret.

  - `state: BetaOrganizationWebhookEndpointState`

    Whether deliveries are sent to the endpoint.

    - `"disabled"`

    - `"enabled"`

  - `updated_at: string`

    When the endpoint was last changed, in RFC 3339 format.

    format: date-time

  - `url: string`

    The HTTPS URL that deliveries are sent to.

## Example

```bash
curl https://api.anthropic.com/v1/organizations/webhooks \
    -H 'Content-Type: application/json' \
    -H 'anthropic-version: 2026-10-21' \
    -H 'anthropic-beta: webhooks-2026-10-07' \
    -H "Authorization: Bearer $ANTHROPIC_API_KEY" \
    -d '{
          "enabled_events": [
            "user_profile.enforcement_action_opened",
            "user_profile.enforcement_action_resolved"
          ],
          "url": "https://example.com/anthropic-webhooks",
          "name": "Enforcement actions"
        }'
```

### Response (200)

```json
{
  "id": "id",
  "created_at": "2019-12-27T18:11:19.117Z",
  "description": "description",
  "disabled_reason": "disabled_reason",
  "enabled_events": [
    "external_key.failed"
  ],
  "name": "name",
  "signing_secret": "signing_secret",
  "state": "disabled",
  "updated_at": "2019-12-27T18:11:19.117Z",
  "url": "url"
}
```