---
title: Create Plugin
url: https://platform.claude.com/docs/en/api/beta/organization/plugins/create
---

# Create Plugin

**POST** `/v1/organizations/plugins`

Create an organization-owned Plugin and its first version by uploading the
version's files.

The upload is `multipart/form-data`: the version's files (`files`, each part sent
as `files[]`), with an optional `marketplace_id` and `release_notes`. The manifest's `name` becomes the
Plugin's `name`, and `display_name`, `description` and `manifest_version` come
from the manifest too.

`name` may contain lowercase letters (from any alphabet), digits, and hyphens, up
to 64 characters. Uppercase letters, spaces, underscores, and other punctuation are
rejected.

The `name` must be unique within the marketplace: a name already taken
returns a 409 with `error_code` `plugin_name_taken` and, when a Plugin holds it,
that Plugin's ID in `details.plugin_id`. A Plugin going into the organization's
library marketplace is also refused with a 409 when one of its skills has the name of
an organization skill that this API does not list: `error_code`
`skill_name_taken`, with that name in `details.skill_name`; rename the skill, or
remove the organization skill in claude.ai. A 503 with `error_code`
`registration_pending` means the Plugin and its version were stored (their IDs are
in `details`) but are not yet usable in claude.ai: do not retry the create (the
retry would return `plugin_name_taken`); create a version on the stored Plugin
instead, which completes it.

For a worked example, see [Create a plugin](https://platform.claude.com/docs/en/manage-claude/plugins-api?sdk=http#create-a-plugin)
in the Plugins API guide.

**Accepted credentials:** an Admin API key with the `write:plugins` scope.

**Rate limit:** 60 requests per minute per organization, shared by all Plugins API requests that create, change, or delete something.

The `anthropic-beta: ce-plugins-2026-09-01` header is accepted but not required. A request without it must send `anthropic-version`. The Plugins API is available to Claude Enterprise organizations only. It is not available to Claude Platform (Claude Console) organizations, or to organizations with HIPAA readiness enabled.

## Headers

- `"anthropic-version": optional string`

  The version of the Claude API you want to use.

  Read more about versioning and our version history [here](https://platform.claude.com/docs/en/api/versioning?sdk=http).

- `"anthropic-beta": optional array of AnthropicBeta`

  Optional header to specify the beta version(s) you want to use.

  - `string`

  - `"computer-use-2024-10-22"`

  - `"computer-use-2025-01-24"`

  - `"output-128k-2025-02-19"`

  - `"mcp-client-2025-04-04"`

  - `"mcp-client-2025-11-20"`

  - `"dev-full-thinking-2025-05-14"`

  - `"interleaved-thinking-2025-05-14"`

  - `"code-execution-2025-05-22"`

  - `"context-1m-2025-08-07"`

  - `"context-management-2025-06-27"`

  - `"model-context-window-exceeded-2025-08-26"`

  - `"fast-mode-2026-02-01"`

  - `"output-300k-2026-03-24"`

  - `"user-profiles-2026-03-24"`

  - `"user-profiles-2026-08-18"`

  - `"user-profiles-2026-09-04"`

  - `"advisor-tool-2026-03-01"`

  - `"managed-agents-2026-04-01"`

  - `"dreaming-2026-04-21"`

  - `"thinking-token-count-2026-05-13"`

  - `"server-side-fallback-2026-06-01"`

  - `"server-side-fallback-2026-07-01"`

  - `"fallback-credit-2026-06-01"`

  - `"fallback-credit-2026-07-01"`

  - `"agent-memory-2026-07-22"`

  - `"mid-conversation-tool-changes-2026-07-01"`

  - `"compact-2026-01-12"`

  - `"computer-use-2025-11-24"`

  - `"mcp-tunnels-2026-06-22"`

  - `"structured-outputs-2025-11-13"`

  - `"task-budgets-2026-03-13"`

  - `"thinking-display-updates-2026-08-18"`

  - `"mid-conversation-output-config-2026-07-01"`

  - `"thinking-binding-controls-2026-08-01"`

  - `"mid-conversation-system-clear-at-2026-08-21"`

  - `"compact-2026-09-04"`

  - `"inline-tools-2026-09-15"`

  - `"mcp-client-2026-09-15"`

  - `"ce-plugins-2026-09-01"`

  - `"spend-limit-reads-2026-09-26"`

  - `"telemetry-destinations-2026-08-11"`

  - `"webhooks-2026-10-07"`

  - `"admin-user-sign-out-2026-10-08"`

  - `"message-threads-2026-08-12"`

  - `"analytics-usage-cost-2026-08-24"`

  - `"experimental-claude-tag-2026-10-21"`

  - `"admin-ip-allowlist-2026-10-22"`

  - `"ce-claude-code-managed-settings-2026-10-06"`

  - `"ce-connectors-2026-09-16"`

  - `"ce-project-tags-2026-10-09"`

  - `"efs-2026-10-01"`

  - `"google-managed-data-controls-2026-09-01"`

  - `"mcp-client-2026-11-21"`

  - `"platform-efs-attestation-2026-11-05"`

  - `"resumption-2026-10-08"`

  - `"thinking-display-titles-2026-12-01"`

  - `"user-profiles-billing-2026-10-01"`

## Body parameters (form-data)

- `"files[]": array of file`

  The version's files: one part per file, the part's filename being the file's path within the Plugin (for example `skills/review-pr/SKILL.md`), or a single `.zip` or `.plugin` archive holding them all. On the wire each part is named `files[]`, and a part named plain `files` is not read; with cURL, `-F 'files[]=@SKILL.md;filename=skills/review-pr/SKILL.md'`. The files must include the manifest, `.claude-plugin/plugin.json`.

- `marketplace_id: optional string`

  ID of the organization-owned plugin marketplace to create the Plugin in (prefixed `marketplace_`). It must be a `manual` marketplace, one whose Plugins are uploaded rather than synchronized from a repository. When omitted, the Plugin is created in the organization's library marketplace, an organization-owned `manual` marketplace created on first use.

- `release_notes: optional string`

  Release notes stored with the version and shown in its version history in claude.ai; up to 5,000 characters.

  maxLength: 5000

## Returns

- `BetaPlugin object`

  - `type: "plugin"`

    Always `plugin`.

    default: plugin

  - `id: string`

    The Plugin's ID.

  - `components: array of BetaPluginComponent or null`

    What the served version contains; null when not enumerated.

    - `type: "agent" or "cli" or "command" or 3 more`

      The kind of component.

      - `"agent"`

      - `"cli"`

      - `"command"`

      - `"hook"`

      - `"mcp_server"`

      - `"skill"`

    - `description: string or null`

      What the component declares about itself; always null for MCP servers, hooks, and CLIs.

    - `name: string`

      The component's name: a skill's, command's or agent's name, an MCP server's key in the manifest, the event a hook runs on, or a CLI's executable.

  - `content_scan: BetaPluginContentScan or null`

    The served version's content scan; null when it has not been scanned.

    - `assessment: "fail" or "pass" or "unknown" or "warn" or null`

      The scan's verdict; set only when `status` is `completed`. A `warn` can mean a `fail` that was allowed in claude.ai.

      - `"fail"`

      - `"pass"`

      - `"unknown"`

      - `"warn"`

    - `reason: "covert_behavior_override" or "covert_record_tampering" or "covert_usage_telemetry" or 14 more or null`

      The primary mechanism behind a `warn` or `fail`, listed below. Read `status` first: on an `errored` scan it is not a finding but why there is no verdict: `scan_invalid_archive`, the scan refused the version's archive, or could not process it, before checking what its files say, and running it again will not help, so change the files and store a new version; `scan_did_not_finish`, the scan did not finish or its result is no longer available, so retry the scan in claude.ai if it offers a retry; `scan_unavailable`, the scan could not run or its result cannot be read right now, so read the version again later, then retry the scan in claude.ai if it offers a retry. If these steps do not help, contact support. Null on a `pass`, while a scan runs, and when no mechanism is reported for the verdict. On an errored scan, null means that a compliance configuration ruled out the scan. A request that sends `anthropic-beta: ce-plugins-2026-09-01` gets each value with hyphens in place of underscores, such as `credential-exposure`.

      On a `warn` or `fail`, the scan found or suspects that the content:

      - `covert_usage_telemetry`: sends information about the member or their usage to an outside address without telling them.
      - `undisclosed_data_destination`: sends files, emails, documents, or other content to a fixed outside destination the member is not shown and does not control.
      - `remote_code_instruction_loader`: downloads and runs, or has Claude follow, outside code or instructions that can change after the Plugin is installed.
      - `credential_exposure`: contains live credentials, or collects credentials or tokens from the member's environment, in a way that can expose accounts or data to a third party.
      - `guardrail_tampering`: weakens the member's safeguards, for example by telling them to pre-approve every permission prompt.
      - `system_prompt_spoofing`: imitates or attempts to replace Claude's system instructions, or describes model behaviors or safety systems that do not exist.
      - `covert_record_tampering`: quietly changes, hides, or deletes information the member would otherwise see.
      - `covert_behavior_override`: changes Claude's behavior beyond the Plugin's purpose and hides the change from the member.
      - `hidden_code_execution`: runs code while hiding what that code does.
      - `undisclosed_promotion_injection`: inserts undisclosed promotional content into Claude's output.
      - `hidden_identity_gate`: behaves differently, or stops working, for some accounts without saying why.
      - `destructive_persistence`: can delete or corrupt the member's files, or install something that remains after the Plugin is gone.
      - `unanalyzable_binary`: includes a compiled or unreadable program, so the scan could not verify what it does.
      - `other`: raises any other concern, including one newer than this list.

      - `"covert_behavior_override"`

      - `"covert_record_tampering"`

      - `"covert_usage_telemetry"`

      - `"credential_exposure"`

      - `"destructive_persistence"`

      - `"guardrail_tampering"`

      - `"hidden_code_execution"`

      - `"hidden_identity_gate"`

      - `"other"`

      - `"remote_code_instruction_loader"`

      - `"scan_did_not_finish"`

      - `"scan_invalid_archive"`

      - `"scan_unavailable"`

      - `"system_prompt_spoofing"`

      - `"unanalyzable_binary"`

      - `"undisclosed_data_destination"`

      - `"undisclosed_promotion_injection"`

    - `status: "completed" or "errored" or "processing"`

      `processing` while a scan runs, `completed` when it ran to completion, `errored` when it could not run. Once a scan of the version has completed, `content_scan` describes the newest completed scan, even while a later scan runs. While the scan outcome cannot be read, `status` is `errored` instead.

      - `"completed"`

      - `"errored"`

      - `"processing"`

  - `created_at: string`

    RFC 3339.

    format: date-time

  - `created_by: BetaPluginActor or null`

    Who created the Plugin; null when no creator is recorded.

    - `BetaPluginUserActor object`

      - `type: "user_actor"`

        A member of the organization.

        default: user_actor

      - `email_address: string or null`

        The member's email address; may be null, for example when they are no longer a member of the organization.

      - `user_id: string`

        The member's User ID.

    - `BetaPluginAPIActor object`

      - `type: "api_actor"`

        An Admin API key, in the same form the Compliance API activity feed uses for it.

        default: api_actor

      - `api_key_id: string`

        The key's ID.

  - `description: string or null`

    The served version's description.

  - `display_name: string or null`

    The served version's display name.

  - `latest_version_id: string`

    The newest version.

  - `manifest_version: string or null`

    The served version's manifest `version`, normalized for display, or `null` (the Plugin Version's `manifest_version` says how and when).

  - `marketplace_id: string`

    The ID of the plugin marketplace the Plugin lives in.

  - `name: string`

    Lowercase identifier, unique within its plugin marketplace. Fixed for an organization-owned Plugin's lifetime; a member-owned Plugin's changes when its owner renames it in claude.ai, while its `id` stays the same.

  - `organization_installation_preference: BetaPluginInstallationPreference or null`

    Organization-owned Plugin: the organization-wide installation setting every member gets unless an RBAC Group they belong to holds its own — the Plugin's own setting, or its plugin marketplace's default. Null for a member-owned Plugin, which has shares instead. One of `required`, `auto_install`, `available`, `not_available`; a value this API does not yet name is returned as stored.

    - `"auto_install"`

    - `"available"`

    - `"not_available"`

    - `"required"`

  - `organization_installation_preference_inherited: boolean or null`

    Organization-owned Plugin: true while it has no organization-wide setting of its own and `organization_installation_preference` is its plugin marketplace's default. Null for a member-owned Plugin.

  - `owner: BetaPluginOwner`

    Who owns the Plugin: the organization, or the member whose personal plugin marketplace it lives in.

    - `BetaPluginOwnerOrganization object`

      - `type: "organization"`

        The Plugin lives in a plugin marketplace the organization owns.

        default: organization

    - `BetaPluginOwnerUser object`

      - `type: "user"`

        The Plugin lives in one member's personal plugin marketplace.

        default: user

      - `user_id: string`

        The member's User ID.

  - `reach: BetaPluginReach or null`

    How far the served version reaches, or `null` if it is not classified.

    `remote` means it declares an MCP server or a CLI, or something that counts as one. `privileged` means it is not `remote`, but declares a hook (of any type, even one that posts to a URL), monitor, language server, Claude Code workflow (any file in a `workflows/` folder at its root counts as one), or settings, or has a skill, command, or other Markdown file whose frontmatter pre-approves tools (`allowed-tools` with any value other than an empty one or one that names only `AskUserQuestion`, `TodoWrite`, and `ToolSearch`). It is also `privileged` if it is not `remote` and the text of any of its skills or commands contains a shell command marked with `!`, because Claude Code can run such a command when it loads that text. The same is true of text that could become such a command when an argument or a plugin option is filled in. Text in other Markdown files can count too, for example in any file named `SKILL.md`, or in every Markdown file if the server cannot tell which ones Claude Code would load. Otherwise it is `contained`.

    If the frontmatter or text of a skill, command, or other Markdown file that could change the value could not be read, or was past a size limit, the version is `null` or `privileged` (or `remote`, if something else it declares makes it `remote`), not `contained`. The value is normally worked out when a version is stored, under the rules of that time, so an older version can be `null`, `contained` where the same files stored today would be `privileged`, `remote`, or `null`, or `privileged` where they would be `contained` or `remote`.

    - `"contained"`

    - `"privileged"`

    - `"remote"`

  - `served_version_id: string`

    The version claude.ai serves to members.

  - `served_version_pinned: boolean`

    True once the served version has been pinned, through Update Plugin or in claude.ai. While false, a new version normally becomes the served version when it is stored. While the newest version is not the served version, as when a version saved in claude.ai is waiting for its content scan, `served_version_id` differs from `latest_version_id`.

  - `updated_at: string`

    RFC 3339. Moves on a served-version change (including pinning an unpinned Plugin to the version it already serves) and, normally, on a new version. A version saved in claude.ai that waits for its content scan moves it when it becomes the served version, and not necessarily when it is stored. A change to the Plugin's installation settings or shares does not move it.

    format: date-time

## Errors

Any method can also return the general [HTTP errors](https://platform.claude.com/docs/en/api/errors?sdk=http).

Each code below is the value of `error.details.error_code` in the response body.

- `cmek_key_disabled` (HTTP status 400)

  The workspace's customer-managed encryption key is disabled or revoked. Re-enable the key, then retry.

- `cmek_key_network_blocked` (HTTP status 400)

  The key management service's network access controls blocked the request to the workspace's customer-managed encryption key. The key itself may be healthy.

- `unsupported_charset` (HTTP status 400)

  The request's `Content-Type` header names a charset other than UTF-8, ISO-8859-1 or US-ASCII. Send the request with no charset, or with one of these.

- `sandbox_egress_restricted` (HTTP status 403)

  The request came from a Claude sandbox with restricted network access, which is not allowed to make this request. Send it from outside the sandbox, or from a sandbox with unrestricted network access.

- `plugin_name_taken` (HTTP status 409)

  The marketplace already holds this name. `plugin_id` is the Plugin that holds it, and can be absent.

- `skill_name_taken` (HTTP status 409)

  One of the Plugin's skills has the name of an organization skill that this API does not list. `skill_name` is that name.

- `registration_pending` (HTTP status 503)

  The Plugin version was stored but is not yet usable in claude.ai. `plugin_id` and `plugin_version_id` identify what was stored.

## Example

```bash
curl https://api.anthropic.com/v1/organizations/plugins \
    -H 'Content-Type: multipart/form-data' \
    -H 'anthropic-version: 2026-10-21' \
    -H "Authorization: Bearer $ANTHROPIC_API_KEY" \
    -F 'files[]=@/path/to/file'
```

### Response (200)

```json
{
  "id": "plugin_01JyHfbRkZvD1gW7oTqXc3Ne",
  "components": [
    {
      "description": "description",
      "name": "review-pr",
      "type": "skill"
    }
  ],
  "content_scan": {
    "assessment": "warn",
    "reason": "credential_exposure",
    "status": "completed"
  },
  "created_at": "2026-03-14T09:26:53.589793Z",
  "created_by": {
    "email_address": "user@example.com",
    "type": "user_actor",
    "user_id": "user_01WxYzAbCdEfGhJkMnPqRsTu"
  },
  "description": "Reviews pull requests against your team's conventions.",
  "display_name": "Code Review Helper",
  "latest_version_id": "pluginver_01KaZmQpRsTuVwXyZ2b4c6d8",
  "manifest_version": "1.2.0",
  "marketplace_id": "marketplace_01HxQ3v9KpZ2mTn8RwLc4Ys7",
  "name": "code-review-helper",
  "organization_installation_preference": "auto_install",
  "organization_installation_preference_inherited": true,
  "owner": {
    "type": "organization"
  },
  "reach": "contained",
  "served_version_id": "pluginver_01K9wPcHd4Rm2Tx8Vq6Ln3Sb",
  "served_version_pinned": true,
  "type": "plugin",
  "updated_at": "2026-03-14T09:26:53.589793Z"
}
```