---
title: Create Plugin Version
url: https://platform.claude.com/docs/en/api/beta/organization/plugins/versions/create
---

# Create Plugin Version

**POST** `/v1/organizations/plugins/{plugin_id}/versions`

Add a version to an organization-owned Plugin by uploading the new version's
files; it becomes the version served to members unless the Plugin's served version
has been pinned.

The upload is the same `multipart/form-data` as creating a Plugin: the version's
files (`files`, each part sent as `files[]`) and optional `release_notes`. The uploaded manifest's `name`
must equal the Plugin's `name`. Returns the stored version; read the Plugin back to
see which version it serves.

Only a Plugin in a `manual` marketplace takes uploads; a Plugin synchronized from
a repository gets its versions from the repository. When the Plugin is in the
organization's library marketplace, a version that adds a skill with the name of an
organization skill that this API does not list is refused with a 409: `error_code`
`skill_name_taken`, with that name in `details.skill_name`. A 503 with `error_code`
`registration_pending` means the version was stored but is not yet usable; a later
version create on the Plugin completes it.

For a worked example, see [Create a version](https://platform.claude.com/docs/en/manage-claude/plugins-api?sdk=http#create-a-version)
in the Plugins API guide.

**Accepted credentials:** an Admin API key with the `write:plugins` scope.

**Rate limit:** 60 requests per minute per organization, shared by all Plugins API requests that create, change, or delete something.

The `anthropic-beta: ce-plugins-2026-09-01` header is accepted but not required. A request without it must send `anthropic-version`. The Plugins API is available to Claude Enterprise organizations only. It is not available to Claude Platform (Claude Console) organizations, or to organizations with HIPAA readiness enabled.

## Path parameters

- `plugin_id: string`

  ID of the Plugin (prefixed `plugin_`).

## Headers

- `"anthropic-version": optional string`

  The version of the Claude API you want to use.

  Read more about versioning and our version history [here](https://platform.claude.com/docs/en/api/versioning?sdk=http).

- `"anthropic-beta": optional array of AnthropicBeta`

  Optional header to specify the beta version(s) you want to use.

  - `string`

  - `"computer-use-2024-10-22"`

  - `"computer-use-2025-01-24"`

  - `"output-128k-2025-02-19"`

  - `"mcp-client-2025-04-04"`

  - `"mcp-client-2025-11-20"`

  - `"dev-full-thinking-2025-05-14"`

  - `"interleaved-thinking-2025-05-14"`

  - `"code-execution-2025-05-22"`

  - `"context-1m-2025-08-07"`

  - `"context-management-2025-06-27"`

  - `"model-context-window-exceeded-2025-08-26"`

  - `"fast-mode-2026-02-01"`

  - `"output-300k-2026-03-24"`

  - `"user-profiles-2026-03-24"`

  - `"user-profiles-2026-08-18"`

  - `"user-profiles-2026-09-04"`

  - `"advisor-tool-2026-03-01"`

  - `"managed-agents-2026-04-01"`

  - `"dreaming-2026-04-21"`

  - `"thinking-token-count-2026-05-13"`

  - `"server-side-fallback-2026-06-01"`

  - `"server-side-fallback-2026-07-01"`

  - `"fallback-credit-2026-06-01"`

  - `"fallback-credit-2026-07-01"`

  - `"agent-memory-2026-07-22"`

  - `"mid-conversation-tool-changes-2026-07-01"`

  - `"compact-2026-01-12"`

  - `"computer-use-2025-11-24"`

  - `"mcp-tunnels-2026-06-22"`

  - `"structured-outputs-2025-11-13"`

  - `"task-budgets-2026-03-13"`

  - `"thinking-display-updates-2026-08-18"`

  - `"mid-conversation-output-config-2026-07-01"`

  - `"thinking-binding-controls-2026-08-01"`

  - `"mid-conversation-system-clear-at-2026-08-21"`

  - `"compact-2026-09-04"`

  - `"inline-tools-2026-09-15"`

  - `"mcp-client-2026-09-15"`

  - `"ce-plugins-2026-09-01"`

  - `"spend-limit-reads-2026-09-26"`

  - `"telemetry-destinations-2026-08-11"`

  - `"webhooks-2026-10-07"`

  - `"admin-user-sign-out-2026-10-08"`

  - `"message-threads-2026-08-12"`

  - `"analytics-usage-cost-2026-08-24"`

  - `"experimental-claude-tag-2026-10-21"`

  - `"admin-ip-allowlist-2026-10-22"`

  - `"ce-claude-code-managed-settings-2026-10-06"`

  - `"ce-connectors-2026-09-16"`

  - `"ce-project-tags-2026-10-09"`

  - `"efs-2026-10-01"`

  - `"google-managed-data-controls-2026-09-01"`

  - `"mcp-client-2026-11-21"`

  - `"platform-efs-attestation-2026-11-05"`

  - `"resumption-2026-10-08"`

  - `"thinking-display-titles-2026-12-01"`

  - `"user-profiles-billing-2026-10-01"`

## Body parameters (form-data)

- `"files[]": array of file`

  The version's files: one part per file, the part's filename being the file's path within the Plugin (for example `skills/review-pr/SKILL.md`), or a single `.zip` or `.plugin` archive holding them all. On the wire each part is named `files[]`, and a part named plain `files` is not read; with cURL, `-F 'files[]=@SKILL.md;filename=skills/review-pr/SKILL.md'`. The files must include the manifest, `.claude-plugin/plugin.json`.

- `release_notes: optional string`

  Release notes stored with the version and shown in its version history in claude.ai; up to 5,000 characters.

  maxLength: 5000

## Returns

- `BetaPluginVersion object`

  - `type: "plugin_version"`

    Always `plugin_version`.

    default: plugin_version

  - `id: string`

    The version's ID.

  - `components: array of BetaPluginComponent or null`

    What the version contains; null when not enumerated.

    - `type: "agent" or "cli" or "command" or 3 more`

      The kind of component.

      - `"agent"`

      - `"cli"`

      - `"command"`

      - `"hook"`

      - `"mcp_server"`

      - `"skill"`

    - `description: string or null`

      What the component declares about itself; always null for MCP servers, hooks, and CLIs.

    - `name: string`

      The component's name: a skill's, command's or agent's name, an MCP server's key in the manifest, the event a hook runs on, or a CLI's executable.

  - `content_scan: BetaPluginContentScan or null`

    This version's content scan; null when it has not been scanned.

    - `assessment: "fail" or "pass" or "unknown" or "warn" or null`

      The scan's verdict; set only when `status` is `completed`. A `warn` can mean a `fail` that was allowed in claude.ai.

      - `"fail"`

      - `"pass"`

      - `"unknown"`

      - `"warn"`

    - `reason: "covert_behavior_override" or "covert_record_tampering" or "covert_usage_telemetry" or 14 more or null`

      The primary mechanism behind a `warn` or `fail`, listed below. Read `status` first: on an `errored` scan it is not a finding but why there is no verdict: `scan_invalid_archive`, the scan refused the version's archive, or could not process it, before checking what its files say, and running it again will not help, so change the files and store a new version; `scan_did_not_finish`, the scan did not finish or its result is no longer available, so retry the scan in claude.ai if it offers a retry; `scan_unavailable`, the scan could not run or its result cannot be read right now, so read the version again later, then retry the scan in claude.ai if it offers a retry. If these steps do not help, contact support. Null on a `pass`, while a scan runs, and when no mechanism is reported for the verdict. On an errored scan, null means that a compliance configuration ruled out the scan. A request that sends `anthropic-beta: ce-plugins-2026-09-01` gets each value with hyphens in place of underscores, such as `credential-exposure`.

      On a `warn` or `fail`, the scan found or suspects that the content:

      - `covert_usage_telemetry`: sends information about the member or their usage to an outside address without telling them.
      - `undisclosed_data_destination`: sends files, emails, documents, or other content to a fixed outside destination the member is not shown and does not control.
      - `remote_code_instruction_loader`: downloads and runs, or has Claude follow, outside code or instructions that can change after the Plugin is installed.
      - `credential_exposure`: contains live credentials, or collects credentials or tokens from the member's environment, in a way that can expose accounts or data to a third party.
      - `guardrail_tampering`: weakens the member's safeguards, for example by telling them to pre-approve every permission prompt.
      - `system_prompt_spoofing`: imitates or attempts to replace Claude's system instructions, or describes model behaviors or safety systems that do not exist.
      - `covert_record_tampering`: quietly changes, hides, or deletes information the member would otherwise see.
      - `covert_behavior_override`: changes Claude's behavior beyond the Plugin's purpose and hides the change from the member.
      - `hidden_code_execution`: runs code while hiding what that code does.
      - `undisclosed_promotion_injection`: inserts undisclosed promotional content into Claude's output.
      - `hidden_identity_gate`: behaves differently, or stops working, for some accounts without saying why.
      - `destructive_persistence`: can delete or corrupt the member's files, or install something that remains after the Plugin is gone.
      - `unanalyzable_binary`: includes a compiled or unreadable program, so the scan could not verify what it does.
      - `other`: raises any other concern, including one newer than this list.

      - `"covert_behavior_override"`

      - `"covert_record_tampering"`

      - `"covert_usage_telemetry"`

      - `"credential_exposure"`

      - `"destructive_persistence"`

      - `"guardrail_tampering"`

      - `"hidden_code_execution"`

      - `"hidden_identity_gate"`

      - `"other"`

      - `"remote_code_instruction_loader"`

      - `"scan_did_not_finish"`

      - `"scan_invalid_archive"`

      - `"scan_unavailable"`

      - `"system_prompt_spoofing"`

      - `"unanalyzable_binary"`

      - `"undisclosed_data_destination"`

      - `"undisclosed_promotion_injection"`

    - `status: "completed" or "errored" or "processing"`

      `processing` while a scan runs, `completed` when it ran to completion, `errored` when it could not run. Once a scan of the version has completed, `content_scan` describes the newest completed scan, even while a later scan runs. While the scan outcome cannot be read, `status` is `errored` instead.

      - `"completed"`

      - `"errored"`

      - `"processing"`

  - `created_at: string`

    RFC 3339.

    format: date-time

  - `created_by: BetaPluginActor or null`

    Who uploaded this version; null when not recorded.

    - `BetaPluginUserActor object`

      - `type: "user_actor"`

        A member of the organization.

        default: user_actor

      - `email_address: string or null`

        The member's email address; may be null, for example when they are no longer a member of the organization.

      - `user_id: string`

        The member's User ID.

    - `BetaPluginAPIActor object`

      - `type: "api_actor"`

        An Admin API key, in the same form the Compliance API activity feed uses for it.

        default: api_actor

      - `api_key_id: string`

        The key's ID.

  - `description: string or null`

    The manifest's description; null when it declares none. The value can be longer than 500 characters, the limit on `description` in an uploaded manifest. A description that the manifest takes from a `SKILL.md` is cut to its first 500 characters. So if the manifest's description is the first 500 characters of exactly one distinct skill `description` in `components`, that skill `description` is returned instead.

  - `display_name: string or null`

    The manifest's display name; null when it declares none.

  - `manifest_version: string or null`

    The manifest's `version`, normalized for display: one leading `v` or `V` is dropped, and the result is returned only if it is 1 to 64 characters, starts with a digit, and uses only ASCII letters, digits, `.`, `+`, and `-`; otherwise `null`. For example, `"v1.4.0"` is returned as `"1.4.0"`, and `"latest"` as `null`. For a synchronized plugin, the `version` of its `marketplace.json` entry can take the place of the manifest's `version`. It is also `null` for a version stored before claude.ai began recording this field (August 2026).

  - `plugin_id: string`

    The Plugin's ID.

  - `reach: BetaPluginReach or null`

    How far the version reaches: `remote`, `privileged`, `contained`, or `null`, as defined on the Plugin's `reach`.

    - `"contained"`

    - `"privileged"`

    - `"remote"`

  - `release_notes: string or null`

    As supplied with the upload; null when none were supplied.

## Errors

Any method can also return the general [HTTP errors](https://platform.claude.com/docs/en/api/errors?sdk=http).

Each code below is the value of `error.details.error_code` in the response body.

- `cmek_key_disabled` (HTTP status 400)

  The workspace's customer-managed encryption key is disabled or revoked. Re-enable the key, then retry.

- `cmek_key_network_blocked` (HTTP status 400)

  The key management service's network access controls blocked the request to the workspace's customer-managed encryption key. The key itself may be healthy.

- `unsupported_charset` (HTTP status 400)

  The request's `Content-Type` header names a charset other than UTF-8, ISO-8859-1 or US-ASCII. Send the request with no charset, or with one of these.

- `sandbox_egress_restricted` (HTTP status 403)

  The request came from a Claude sandbox with restricted network access, which is not allowed to make this request. Send it from outside the sandbox, or from a sandbox with unrestricted network access.

- `skill_name_taken` (HTTP status 409)

  One of the Plugin's skills has the name of an organization skill that this API does not list. `skill_name` is that name.

- `registration_pending` (HTTP status 503)

  The Plugin version was stored but is not yet usable in claude.ai. `plugin_id` and `plugin_version_id` identify what was stored.

## Example

```bash
curl https://api.anthropic.com/v1/organizations/plugins/$PLUGIN_ID/versions \
    -H 'Content-Type: multipart/form-data' \
    -H 'anthropic-version: 2026-10-21' \
    -H "Authorization: Bearer $ANTHROPIC_API_KEY" \
    -F 'files[]=@/path/to/file'
```

### Response (200)

```json
{
  "id": "pluginver_01KaZmQpRsTuVwXyZ2b4c6d8",
  "components": [
    {
      "description": "description",
      "name": "review-pr",
      "type": "skill"
    }
  ],
  "content_scan": {
    "assessment": "warn",
    "reason": "credential_exposure",
    "status": "completed"
  },
  "created_at": "2026-03-14T09:26:53.589793Z",
  "created_by": {
    "email_address": "user@example.com",
    "type": "user_actor",
    "user_id": "user_01WxYzAbCdEfGhJkMnPqRsTu"
  },
  "description": "Reviews pull requests against your team's conventions.",
  "display_name": "Code Review Helper",
  "manifest_version": "1.2.0",
  "plugin_id": "plugin_01JyHfbRkZvD1gW7oTqXc3Ne",
  "reach": "contained",
  "release_notes": "Adds a review checklist for database migrations.",
  "type": "plugin_version"
}
```