---
title: Create RBAC Group
url: https://platform.claude.com/docs/en/api/beta/organization/rbac_groups/create
---

# Create RBAC Group

**POST** `/v1/organizations/rbac_groups`

Create an RBAC Group in the Claude Enterprise tenant. Groups created via the API have source type `"direct"`.

The RBAC Groups API is available to Claude Enterprise organizations only.

## Headers

- `"anthropic-version": optional string`

  The version of the Claude API you want to use.

  Read more about versioning and our version history [here](https://platform.claude.com/docs/en/api/versioning?sdk=http).

## Body parameters

- `name: string`

  Name of the RBAC Group. Not uniqueness-enforced.

  minLength: 1, maxLength: 255

## Returns

- `BetaRBACGroup object`

  - `type: "rbac_group"`

    Object type.

    For RBAC Groups, this is always `"rbac_group"`.

    default: rbac_group

  - `id: string`

    ID of the RBAC Group.

  - `created_at: string`

    RFC 3339 timestamp of when the RBAC Group was created.

    format: date-time

  - `name: string`

    Name of the RBAC Group. Not uniqueness-enforced.

  - `role_ids: array of string or null`

    RBAC Role IDs attached to this RBAC Group. Role attachment is managed in the admin settings and is read-only on this API. `null` means role data was temporarily unavailable — retry to distinguish from an empty list.

  - `source_type: "direct" or "scim"`

    How the RBAC Group was created: `"direct"` for groups created directly (for example, in the organization's admin settings), `"scim"` for groups provisioned by the identity provider.

    - `"direct"`

    - `"scim"`

  - `updated_at: string`

    RFC 3339 timestamp of when the RBAC Group was last updated.

    format: date-time

## Errors

Any method can also return the general [HTTP errors](https://platform.claude.com/docs/en/api/errors?sdk=http).

Each code below is the value of `error.details.error_code` in the response body.

- `sandbox_egress_restricted` (HTTP status 403)

  The request came from a Claude sandbox with restricted network access, which is not allowed to make this request. Send it from outside the sandbox, or from a sandbox with unrestricted network access.

## Example

```bash
curl https://api.anthropic.com/v1/organizations/rbac_groups \
    -H 'Content-Type: application/json' \
    -H 'anthropic-version: 2026-10-21' \
    -H "Authorization: Bearer $ANTHROPIC_API_KEY" \
    -d '{
          "name": "Engineering"
        }'
```

### Response (200)

```json
{
  "id": "rbac_group_012rppKaSVsmTo6NqRDXQXNF",
  "created_at": "2024-10-30T23:58:27.427722Z",
  "name": "Engineering",
  "role_ids": [
    "rbac_role_016J8xVtKpDq3Wy9ZmN2hR4s"
  ],
  "source_type": "direct",
  "type": "rbac_group",
  "updated_at": "2024-10-30T23:58:27.427722Z"
}
```