---
title: Create Service Account
url: https://platform.claude.com/docs/en/api/beta/organization/service_accounts/create
---

# Create Service Account

**POST** `/v1/organizations/service_accounts`

**Requires an OAuth access token with the `org:admin` scope**, from `ant auth login --scope org:admin` or a workload identity federation rule; Admin API keys are not accepted. See [Manage WIF with the Admin API](https://platform.claude.com/docs/en/manage-claude/wif-admin-api?sdk=http).

Create a service account.

A service account is a named workload identity that federation rules
target. `organization_role` is `developer` (default) or `admin`. A token
with `org:admin` scope can do only what the service account's roles allow.
To create an `admin`-role service account, you may need an interactive
credential (a user OAuth token or a Console session). See [Permissions and
constraints](https://platform.claude.com/docs/en/manage-claude/wif-admin-api?sdk=http#permissions-and-constraints).

## Headers

- `"anthropic-version": optional string`

  The version of the Claude API you want to use.

  Read more about versioning and our version history [here](https://platform.claude.com/docs/en/api/versioning?sdk=http).

- `"anthropic-beta": optional array of AnthropicBeta`

  Optional header to specify the beta version(s) you want to use.

  - `string`

  - `"computer-use-2024-10-22"`

  - `"computer-use-2025-01-24"`

  - `"output-128k-2025-02-19"`

  - `"mcp-client-2025-04-04"`

  - `"mcp-client-2025-11-20"`

  - `"dev-full-thinking-2025-05-14"`

  - `"interleaved-thinking-2025-05-14"`

  - `"code-execution-2025-05-22"`

  - `"context-1m-2025-08-07"`

  - `"context-management-2025-06-27"`

  - `"model-context-window-exceeded-2025-08-26"`

  - `"fast-mode-2026-02-01"`

  - `"output-300k-2026-03-24"`

  - `"user-profiles-2026-03-24"`

  - `"user-profiles-2026-08-18"`

  - `"user-profiles-2026-09-04"`

  - `"advisor-tool-2026-03-01"`

  - `"managed-agents-2026-04-01"`

  - `"dreaming-2026-04-21"`

  - `"thinking-token-count-2026-05-13"`

  - `"server-side-fallback-2026-06-01"`

  - `"server-side-fallback-2026-07-01"`

  - `"fallback-credit-2026-06-01"`

  - `"fallback-credit-2026-07-01"`

  - `"agent-memory-2026-07-22"`

  - `"mid-conversation-tool-changes-2026-07-01"`

  - `"compact-2026-01-12"`

  - `"computer-use-2025-11-24"`

  - `"mcp-tunnels-2026-06-22"`

  - `"structured-outputs-2025-11-13"`

  - `"task-budgets-2026-03-13"`

  - `"thinking-display-updates-2026-08-18"`

  - `"mid-conversation-output-config-2026-07-01"`

  - `"thinking-binding-controls-2026-08-01"`

  - `"mid-conversation-system-clear-at-2026-08-21"`

  - `"compact-2026-09-04"`

  - `"inline-tools-2026-09-15"`

  - `"mcp-client-2026-09-15"`

  - `"ce-plugins-2026-09-01"`

  - `"spend-limit-reads-2026-09-26"`

  - `"telemetry-destinations-2026-08-11"`

  - `"webhooks-2026-10-07"`

  - `"admin-user-sign-out-2026-10-08"`

  - `"message-threads-2026-08-12"`

  - `"analytics-usage-cost-2026-08-24"`

  - `"experimental-claude-tag-2026-10-21"`

  - `"admin-ip-allowlist-2026-10-22"`

  - `"ce-claude-code-managed-settings-2026-10-06"`

  - `"ce-connectors-2026-09-16"`

  - `"ce-project-tags-2026-10-09"`

  - `"efs-2026-10-01"`

  - `"google-managed-data-controls-2026-09-01"`

  - `"mcp-client-2026-11-21"`

  - `"platform-efs-attestation-2026-11-05"`

  - `"resumption-2026-10-08"`

  - `"thinking-display-titles-2026-12-01"`

  - `"user-profiles-billing-2026-10-01"`

## Body parameters

- `name: string`

  Slug identifier (lowercase, digits, hyphens). Unique within the organization; a duplicate name returns 409.

  minLength: 1, maxLength: 255

- `description: optional string or null`

  Optional free-text description.

  maxLength: 2000

- `organization_role: optional "admin" or "developer"`

  Org-level role. Defaults to `developer`.

  - `"admin"`

  - `"developer"`

## Returns

- `BetaServiceAccount object`

  Named non-human identity within the caller's organization.

  A service account is a pure identity: name + org. Authorization lives on
  whatever references it (federation rules).

  - `type: "service_account"`

    default: service_account

  - `id: string`

    Tagged ID of the service account.

  - `archived_at: string or null`

    If set, this service account is archived.

    format: date-time

  - `archived_by_actor_id: string or null`

    Tagged ID (`user_`/`svac_`) of the actor that archived this service account.

  - `created_at: string`

    When this service account was created.

    format: date-time

  - `created_by_actor_id: string or null`

    Tagged ID (`user_`/`svac_`) of the actor that created this service account.

  - `description: string or null`

    Optional free-text description.

  - `name: string`

    Admin-chosen slug identifier.

  - `organization_role: "admin" or "developer"`

    Org-level role. A token with `org:admin` scope can do only what the service account's roles allow. Rules granting `org:admin` are managed in the Console.

    - `"admin"`

    - `"developer"`

  - `updated_at: string`

    When this service account was last updated.

    format: date-time

  - `updated_by_actor_id: string or null`

    Tagged ID (`user_`/`svac_`) of the actor that last updated this service account.

## Errors

Any method can also return the general [HTTP errors](https://platform.claude.com/docs/en/api/errors?sdk=http).

Each code below is the value of `error.details.error_code` in the response body.

- `sandbox_egress_restricted` (HTTP status 403)

  The request came from a Claude sandbox with restricted network access, which is not allowed to make this request. Send it from outside the sandbox, or from a sandbox with unrestricted network access.

## Example

```bash
curl https://api.anthropic.com/v1/organizations/service_accounts \
    -H 'Content-Type: application/json' \
    -H 'anthropic-version: 2026-10-21' \
    -H "Authorization: Bearer $ANTHROPIC_API_KEY" \
    -d '{
          "name": "ci-deploy-bot"
        }'
```

### Response (200)

```json
{
  "id": "svac_01SDCCSbTxrXDpWc1phhtcfK",
  "archived_at": "2019-12-27T18:11:19.117Z",
  "archived_by_actor_id": "archived_by_actor_id",
  "created_at": "2024-10-30T23:58:27.427722Z",
  "created_by_actor_id": "created_by_actor_id",
  "description": "description",
  "name": "ci-deploy-bot",
  "organization_role": "admin",
  "type": "service_account",
  "updated_at": "2024-10-30T23:58:27.427722Z",
  "updated_by_actor_id": "updated_by_actor_id"
}
```