---
title: Create Service Account Workspace Member
url: https://platform.claude.com/docs/en/api/beta/organization/workspaces/service_accounts/add
---

# Create Service Account Workspace Member

**POST** `/v1/organizations/workspaces/{workspace_id}/service_accounts`

**Requires an OAuth access token with the `org:admin` scope**, from `ant auth login --scope org:admin` or a workload identity federation rule; Admin API keys are not accepted. See [Manage WIF with the Admin API](https://platform.claude.com/docs/en/manage-claude/wif-admin-api?sdk=http).

Add a service account to a workspace with the given `workspace_role`.

The role determines what the service account can do in the workspace and
which workspace-scoped permissions it can be granted when authenticating
through federation. Every service account is already an implicit
`workspace_user` member of the default workspace; adding it explicitly
assigns a chosen role. If the service account is already an explicit
member of the workspace, its `workspace_role` is replaced with the
value supplied here. Archived workspaces return 400. Archived service
accounts cannot be added and are rejected.

## Path parameters

- `workspace_id: string`

  ID of the workspace.

## Headers

- `"anthropic-version": optional string`

  The version of the Claude API you want to use.

  Read more about versioning and our version history [here](https://platform.claude.com/docs/en/api/versioning?sdk=http).

- `"anthropic-beta": optional array of AnthropicBeta`

  Optional header to specify the beta version(s) you want to use.

  - `string`

  - `"computer-use-2024-10-22"`

  - `"computer-use-2025-01-24"`

  - `"output-128k-2025-02-19"`

  - `"mcp-client-2025-04-04"`

  - `"mcp-client-2025-11-20"`

  - `"dev-full-thinking-2025-05-14"`

  - `"interleaved-thinking-2025-05-14"`

  - `"code-execution-2025-05-22"`

  - `"context-1m-2025-08-07"`

  - `"context-management-2025-06-27"`

  - `"model-context-window-exceeded-2025-08-26"`

  - `"fast-mode-2026-02-01"`

  - `"output-300k-2026-03-24"`

  - `"user-profiles-2026-03-24"`

  - `"user-profiles-2026-08-18"`

  - `"user-profiles-2026-09-04"`

  - `"advisor-tool-2026-03-01"`

  - `"managed-agents-2026-04-01"`

  - `"dreaming-2026-04-21"`

  - `"thinking-token-count-2026-05-13"`

  - `"server-side-fallback-2026-06-01"`

  - `"server-side-fallback-2026-07-01"`

  - `"fallback-credit-2026-06-01"`

  - `"fallback-credit-2026-07-01"`

  - `"agent-memory-2026-07-22"`

  - `"mid-conversation-tool-changes-2026-07-01"`

  - `"compact-2026-01-12"`

  - `"computer-use-2025-11-24"`

  - `"mcp-tunnels-2026-06-22"`

  - `"structured-outputs-2025-11-13"`

  - `"task-budgets-2026-03-13"`

  - `"thinking-display-updates-2026-08-18"`

  - `"mid-conversation-output-config-2026-07-01"`

  - `"thinking-binding-controls-2026-08-01"`

  - `"mid-conversation-system-clear-at-2026-08-21"`

  - `"compact-2026-09-04"`

  - `"inline-tools-2026-09-15"`

  - `"mcp-client-2026-09-15"`

  - `"ce-plugins-2026-09-01"`

  - `"spend-limit-reads-2026-09-26"`

  - `"telemetry-destinations-2026-08-11"`

  - `"webhooks-2026-10-07"`

  - `"admin-user-sign-out-2026-10-08"`

  - `"message-threads-2026-08-12"`

  - `"analytics-usage-cost-2026-08-24"`

  - `"experimental-claude-tag-2026-10-21"`

  - `"admin-ip-allowlist-2026-10-22"`

  - `"ce-claude-code-managed-settings-2026-10-06"`

  - `"ce-connectors-2026-09-16"`

  - `"ce-project-tags-2026-10-09"`

  - `"efs-2026-10-01"`

  - `"google-managed-data-controls-2026-09-01"`

  - `"mcp-client-2026-11-21"`

  - `"platform-efs-attestation-2026-11-05"`

  - `"resumption-2026-10-08"`

  - `"thinking-display-titles-2026-12-01"`

  - `"user-profiles-billing-2026-10-01"`

## Body parameters

- `service_account_id: string`

  Tagged service account ID to add.

- `workspace_role: BetaNoBillingWorkspaceRole`

  Role to assign to the service account in this workspace.

  - `"workspace_admin"`

  - `"workspace_developer"`

  - `"workspace_restricted_developer"`

  - `"workspace_user"`

## Returns

- `BetaServiceAccountWorkspaceMember object`

  - `type: "service_account_workspace_member"`

    default: service_account_workspace_member

  - `created_by_actor_id: string or null`

    Tagged ID (`user_...`/`svac_...`) of the actor who created this membership.

  - `implicit: boolean or null`

    True when this is the implicit default-workspace membership every service account has when no explicit membership exists. Implicit memberships have role `workspace_user` and cannot be removed.

  - `service_account_id: string`

    Tagged service account ID (`svac_...`).

  - `workspace_id: string`

    Tagged workspace ID (`wrkspc_...`).

  - `workspace_role: BetaWorkspaceRole`

    Role of the service account in this workspace. Service accounts cannot hold the `workspace_billing` role.

    - `"workspace_admin"`

    - `"workspace_billing"`

    - `"workspace_developer"`

    - `"workspace_restricted_developer"`

    - `"workspace_user"`

## Errors

Any method can also return the general [HTTP errors](https://platform.claude.com/docs/en/api/errors?sdk=http).

Each code below is the value of `error.details.error_code` in the response body.

- `sandbox_egress_restricted` (HTTP status 403)

  The request came from a Claude sandbox with restricted network access, which is not allowed to make this request. Send it from outside the sandbox, or from a sandbox with unrestricted network access.

## Example

```bash
curl https://api.anthropic.com/v1/organizations/workspaces/$WORKSPACE_ID/service_accounts \
    -H 'Content-Type: application/json' \
    -H 'anthropic-version: 2026-10-21' \
    -H "Authorization: Bearer $ANTHROPIC_API_KEY" \
    -d '{
          "service_account_id": "svac_01SDCCSbTxrXDpWc1phhtcfK",
          "workspace_role": "workspace_admin"
        }'
```

### Response (200)

```json
{
  "created_by_actor_id": "created_by_actor_id",
  "implicit": true,
  "service_account_id": "service_account_id",
  "type": "service_account_workspace_member",
  "workspace_id": "workspace_id",
  "workspace_role": "workspace_admin"
}
```