---
title: Create Session (Amazon Bedrock)
url: https://platform.claude.com/docs/en/api/beta/bedrock/sessions/create
---

# Create Session (Amazon Bedrock)

**POST** `/anthropic/v1/sessions`

Creates a session. In a session that has an `s3_mount` or `s3_object` resource, a request with `initial_events` tries to start the sandbox and does not wait for it: if the sandbox does not start, the session is still created. In such a session, `session.error` events report a failed mount or copy, or a `working_directory` that cannot be created, and can report other causes. Messages the session accepted in `initial_events` are kept if the sandbox does not start, so do not send them again. In a session with no S3 resource and no S3 skills folder, a request with `initial_events` can wait for the sandbox and fail if it does not start.

## Headers

- `"anthropic-version": optional string`

  The version of the Claude API you want to use.

  Read more about versioning and our version history [here](https://platform.claude.com/docs/en/api/versioning?sdk=http).

- `"anthropic-beta": optional array of AnthropicBeta`

  This endpoint is in beta: requests must send `managed-agents-2026-04-01` in this header.

  - `string`

  - `"computer-use-2024-10-22"`

  - `"computer-use-2025-01-24"`

  - `"output-128k-2025-02-19"`

  - `"mcp-client-2025-04-04"`

  - `"mcp-client-2025-11-20"`

  - `"dev-full-thinking-2025-05-14"`

  - `"interleaved-thinking-2025-05-14"`

  - `"code-execution-2025-05-22"`

  - `"context-1m-2025-08-07"`

  - `"context-management-2025-06-27"`

  - `"model-context-window-exceeded-2025-08-26"`

  - `"fast-mode-2026-02-01"`

  - `"output-300k-2026-03-24"`

  - `"user-profiles-2026-03-24"`

  - `"user-profiles-2026-08-18"`

  - `"user-profiles-2026-09-04"`

  - `"advisor-tool-2026-03-01"`

  - `"managed-agents-2026-04-01"`

  - `"dreaming-2026-04-21"`

  - `"thinking-token-count-2026-05-13"`

  - `"server-side-fallback-2026-06-01"`

  - `"server-side-fallback-2026-07-01"`

  - `"fallback-credit-2026-06-01"`

  - `"fallback-credit-2026-07-01"`

  - `"agent-memory-2026-07-22"`

  - `"mid-conversation-tool-changes-2026-07-01"`

  - `"compact-2026-01-12"`

  - `"computer-use-2025-11-24"`

  - `"mcp-tunnels-2026-06-22"`

  - `"structured-outputs-2025-11-13"`

  - `"task-budgets-2026-03-13"`

  - `"thinking-display-updates-2026-08-18"`

  - `"mid-conversation-output-config-2026-07-01"`

  - `"thinking-binding-controls-2026-08-01"`

  - `"mid-conversation-system-clear-at-2026-08-21"`

  - `"compact-2026-09-04"`

  - `"inline-tools-2026-09-15"`

  - `"mcp-client-2026-09-15"`

  - `"ce-plugins-2026-09-01"`

  - `"spend-limit-reads-2026-09-26"`

  - `"telemetry-destinations-2026-08-11"`

  - `"webhooks-2026-10-07"`

  - `"admin-user-sign-out-2026-10-08"`

  - `"message-threads-2026-08-12"`

  - `"analytics-usage-cost-2026-08-24"`

  - `"experimental-claude-tag-2026-10-21"`

  - `"admin-ip-allowlist-2026-10-22"`

  - `"ce-claude-code-managed-settings-2026-10-06"`

  - `"ce-connectors-2026-09-16"`

  - `"ce-project-tags-2026-10-09"`

  - `"efs-2026-10-01"`

  - `"google-managed-data-controls-2026-09-01"`

  - `"mcp-client-2026-11-21"`

  - `"platform-efs-attestation-2026-11-05"`

  - `"resumption-2026-10-08"`

  - `"thinking-display-titles-2026-12-01"`

  - `"user-profiles-billing-2026-10-01"`

## Body parameters

- `agent: string or BetaManagedAgentsAgentParams or BetaManagedAgentsBedrockAgentWithOverridesParams`

  Agent identifier. Accepts the `agent` ID string, which pins the latest version for the session, or an `agent` object with both id and version specified.

  - `string`

  - `BetaManagedAgentsAgentParams object`

    Specification for an Agent. Provide a specific `version` or use the short-form `agent="agent_id"` for the most recent version

    - `type: "agent"`

    - `id: string`

      The `agent` ID.

      minLength: 1, maxLength: 128

    - `version: optional number`

      The specific `agent` version to use. Omit to use the latest version. Must be at least 1 if specified.

      format: int32

  - `BetaManagedAgentsBedrockAgentWithOverridesParams object`

    Reference to an `agent` plus optional configuration overrides. Each provided field replaces the agent's value for this session; the agent resource is unchanged.

    - `type: "agent_with_overrides"`

    - `id: string`

      The `agent` ID.

    - `mcp_servers: optional array of BetaManagedAgentsGatewayMCPServerParams or null`

      Replacement MCP server list. Full replacement: the provided array becomes the MCP servers. Send an empty array or null to clear; omit to preserve the agent's servers. Maximum 20.

      - `BetaManagedAgentsAWSAgentCoreGatewayMCPServerParams object`

        MCP server connection through an Amazon Bedrock AgentCore gateway.

        - `type: "aws_agentcore_gateway"`

        - `gateway_arn: string`

          ARN of the gateway. Each server of an agent names a different gateway.

          minLength: 1, maxLength: 2048, pattern: ^arn:aws:bedrock-agentcore:[a-z]{2}(-[a-z]+)+-[0-9]:[0-9]{12}:gateway/([0-9a-z]-?){1,48}-[0-9a-z]{10}$

        - `name: string`

          Unique name for this server, referenced by mcp_toolset configurations. 1-255 characters.

          minLength: 1, maxLength: 255

    - `model: optional string or BetaManagedAgentsBedrockModelConfigParams`

      Replacement model. Amazon Bedrock takes an inference profile ID, such as `us.anthropic.claude-sonnet-5-5`. The prefix of the ID, such as `us.`, `eu.` or `global.`, decides where the model runs. Amazon Bedrock refuses these with a 400 error: a Claude model name (`claude-sonnet-5-5`), an ID with no geography prefix (`anthropic.claude-sonnet-5-5`) and an inference profile ARN. Send the inference profile ID as a string, or as `id` in an object. Omit to use the agent's model.

      - `string`

      - `BetaManagedAgentsBedrockModelConfigParams object`

        An object that defines additional configuration control over model use

        - `id: string`

          The inference profile ID of the model, such as `us.anthropic.claude-sonnet-5-5`.

          minLength: 1, maxLength: 256

        - `effort: optional "low" or "medium" or "high" or 2 more or BetaManagedAgentsEffortLow or BetaManagedAgentsEffortMedium or 3 more or null`

          How hard Claude works on each inference call. Accepts a bare level string (`"high"`) or `{"type": "high"}`. When omitted, the model's default level applies, if the model has one. An agent update that omits it and sends the stored model ID keeps the stored level, if the model still accepts that level.

          - `"low"`

            Low effort. Favors latency over reasoning depth.

          - `"medium"`

            Medium effort. Balances latency and reasoning depth.

          - `"high"`

            High effort. Favors reasoning depth.

          - `"xhigh"`

            Extra-high effort. Not all models accept this level.

          - `"max"`

            Maximum effort. Favors reasoning depth over latency.

          - `BetaManagedAgentsEffortLow object`

            Low effort. Favors latency over reasoning depth.

            - `type: "low"`

          - `BetaManagedAgentsEffortMedium object`

            Medium effort. Balances latency and reasoning depth.

            - `type: "medium"`

          - `BetaManagedAgentsEffortHigh object`

            High effort. Favors reasoning depth.

            - `type: "high"`

          - `BetaManagedAgentsEffortXHigh object`

            Extra-high effort. Not all models accept this level.

            - `type: "xhigh"`

          - `BetaManagedAgentsEffortMax object`

            Maximum effort. Favors reasoning depth over latency.

            - `type: "max"`

    - `skills: optional array of BetaManagedAgentsSandboxSkillParams or null`

      Replacement list of skills folders. Full replacement: the provided array becomes the skills. Send an empty array or null to clear; omit to preserve the agent's skills. Maximum 20.

      - `BetaManagedAgentsSandboxPathSkillParams object`

        A folder in the session's sandbox that contains skills. The session's agent must have the `read` tool enabled.

        - `type: "sandbox_path"`

        - `path: string`

          Absolute path of the folder. Up to 1024 printable ASCII characters, with no ".." segment and no template variable. Not `/mnt/memory` or anything under it, because sessions write there.

          minLength: 1, maxLength: 1024, pattern: ^/[\x20-\x7E]*$

      - `BetaManagedAgentsS3MountSkillParams object`

        An S3 folder that contains skills. It is mounted read-only at `mount_path` each time the session's sandbox starts. If S3 folders and files are not turned on for your account, any request that names this entry fails with a 400 error: ask your AWS contact. The session's `environment_id` must name an AgentCore Runtime on platform version V2, or an endpoint of one, and that runtime's image must be able to mount S3 folders (the Claude Managed Agents for Amazon Bedrock guide shows how to build one). Otherwise the create-session request fails with a 400 error, or every start of the sandbox fails with `s3_mount_error`. The session's agent must have the `read` tool enabled. The sandbox's execution role must be able to list and read the folder. That role is not the one in `execution_identity`.

        - `type: "s3_mount"`

        - `mount_path: string`

          Where the folder is mounted in the sandbox: a path under `/mnt/` of letters, digits, `.`, `_`, `-` and `/`, with no empty, "." or ".." segment and no trailing `/`. Up to 1024 characters, and up to 255 characters in each segment. A segment is the text between two `/`, or the text after the last `/`. Not `/mnt/workspace`, `/mnt/memory`, or anything under either.

          maxLength: 1024, pattern: ^/mnt(/[A-Za-z0-9._-]+)+$

        - `region: string`

          AWS Region of the bucket, such as `us-east-1`.

          minLength: 1, maxLength: 32, pattern: ^[a-z]{2}(-[a-z]+)+-[0-9]+$

        - `s3_uri: string`

          The S3 folder, as `s3://bucket/folder/` with one or more folder names. Up to 1024 characters, with any `{session_id}` filled in. The bucket must be a general purpose bucket. Use the bucket's name, not an access point alias. A folder name can be the template variable `{session_id}`. Send those characters as written: the service replaces them with each session's own ID when that session is created.

          maxLength: 1024, pattern: ^s3://[a-z0-9][a-z0-9.-]{1,61}[a-z0-9](/(\{session_id\}|[A-Za-z0-9][A-Za-z0-9._-]{0,254}))+/?$

    - `system: optional string or null`

      Replacement system prompt. Up to 100,000 characters. Set to null to clear the agent's system prompt; omit to preserve it.

      maxLength: 100000

    - `tools: optional array of BetaManagedAgentsBedrockAgentToolParams or null`

      Replacement tool list. Full replacement: the provided array becomes the tool configuration. Send an empty array or null to clear; omit to preserve the agent's tools. Maximum 256. `web_fetch` and `web_search` are not supported on Amazon Bedrock: a `configs` entry that names either fails with a 400 error.

      - `BetaManagedAgentsAgentToolset20260401Params object`

        Configuration for built-in agent tools. Use this to enable or disable groups of tools available to the agent.

        - `type: "agent_toolset_20260401"`

        - `configs: optional array of BetaManagedAgentsAgentToolConfigParams`

          Per-tool configuration overrides.

          - `BetaManagedAgentsBashToolConfigParams object`

            Configuration override for the bash tool.

            - `type: optional "bash"`

            - `name: "bash"`

              Must be "bash".

            - `enabled: optional boolean or null`

              Whether this tool is enabled and available to Claude. Overrides the default_config setting.

            - `permission_policy: optional BetaManagedAgentsAlwaysAllowPolicy or BetaManagedAgentsAlwaysAskPolicy or BetaManagedAgentsAutoPolicy or null`

              Permission policy for this tool. Controls whether tool calls are auto-approved or require confirmation.

              - `BetaManagedAgentsAlwaysAllowPolicy object`

                Tool calls are automatically approved without user confirmation.

                - `type: "always_allow"`

              - `BetaManagedAgentsAlwaysAskPolicy object`

                Tool calls require user confirmation before execution.

                - `type: "always_ask"`

              - `BetaManagedAgentsAutoPolicy object`

                The server decides each tool call individually: it judges, from the tool, its input, and the session content so far, whether the call is safe to execute or high-risk, and evaluates it to allow when judged safe and to deny when judged high-risk. A call the server cannot reach a judgement on evaluates to ask, or for some causes to deny, for example when the organization is out of credits or has reached a spend limit.

                - `type: "auto"`

          - `BetaManagedAgentsEditToolConfigParams object`

            Configuration override for the edit tool.

            - `type: optional "edit"`

            - `name: "edit"`

              Must be "edit".

            - `enabled: optional boolean or null`

              Whether this tool is enabled and available to Claude. Overrides the default_config setting.

            - `permission_policy: optional BetaManagedAgentsAlwaysAllowPolicy or BetaManagedAgentsAlwaysAskPolicy or BetaManagedAgentsAutoPolicy or null`

              Permission policy for this tool. Controls whether tool calls are auto-approved or require confirmation.

              - `BetaManagedAgentsAlwaysAllowPolicy object`

                Tool calls are automatically approved without user confirmation.

              - `BetaManagedAgentsAlwaysAskPolicy object`

                Tool calls require user confirmation before execution.

              - `BetaManagedAgentsAutoPolicy object`

                The server decides each tool call individually: it judges, from the tool, its input, and the session content so far, whether the call is safe to execute or high-risk, and evaluates it to allow when judged safe and to deny when judged high-risk. A call the server cannot reach a judgement on evaluates to ask, or for some causes to deny, for example when the organization is out of credits or has reached a spend limit.

          - `BetaManagedAgentsReadToolConfigParams object`

            Configuration override for the read tool.

            - `type: optional "read"`

            - `name: "read"`

              Must be "read".

            - `enabled: optional boolean or null`

              Whether this tool is enabled and available to Claude. Overrides the default_config setting.

            - `permission_policy: optional BetaManagedAgentsAlwaysAllowPolicy or BetaManagedAgentsAlwaysAskPolicy or BetaManagedAgentsAutoPolicy or null`

              Permission policy for this tool. Controls whether tool calls are auto-approved or require confirmation.

              - `BetaManagedAgentsAlwaysAllowPolicy object`

                Tool calls are automatically approved without user confirmation.

              - `BetaManagedAgentsAlwaysAskPolicy object`

                Tool calls require user confirmation before execution.

              - `BetaManagedAgentsAutoPolicy object`

                The server decides each tool call individually: it judges, from the tool, its input, and the session content so far, whether the call is safe to execute or high-risk, and evaluates it to allow when judged safe and to deny when judged high-risk. A call the server cannot reach a judgement on evaluates to ask, or for some causes to deny, for example when the organization is out of credits or has reached a spend limit.

          - `BetaManagedAgentsWriteToolConfigParams object`

            Configuration override for the write tool.

            - `type: optional "write"`

            - `name: "write"`

              Must be "write".

            - `enabled: optional boolean or null`

              Whether this tool is enabled and available to Claude. Overrides the default_config setting.

            - `permission_policy: optional BetaManagedAgentsAlwaysAllowPolicy or BetaManagedAgentsAlwaysAskPolicy or BetaManagedAgentsAutoPolicy or null`

              Permission policy for this tool. Controls whether tool calls are auto-approved or require confirmation.

              - `BetaManagedAgentsAlwaysAllowPolicy object`

                Tool calls are automatically approved without user confirmation.

              - `BetaManagedAgentsAlwaysAskPolicy object`

                Tool calls require user confirmation before execution.

              - `BetaManagedAgentsAutoPolicy object`

                The server decides each tool call individually: it judges, from the tool, its input, and the session content so far, whether the call is safe to execute or high-risk, and evaluates it to allow when judged safe and to deny when judged high-risk. A call the server cannot reach a judgement on evaluates to ask, or for some causes to deny, for example when the organization is out of credits or has reached a spend limit.

          - `BetaManagedAgentsGlobToolConfigParams object`

            Configuration override for the glob tool.

            - `type: optional "glob"`

            - `name: "glob"`

              Must be "glob".

            - `enabled: optional boolean or null`

              Whether this tool is enabled and available to Claude. Overrides the default_config setting.

            - `permission_policy: optional BetaManagedAgentsAlwaysAllowPolicy or BetaManagedAgentsAlwaysAskPolicy or BetaManagedAgentsAutoPolicy or null`

              Permission policy for this tool. Controls whether tool calls are auto-approved or require confirmation.

              - `BetaManagedAgentsAlwaysAllowPolicy object`

                Tool calls are automatically approved without user confirmation.

              - `BetaManagedAgentsAlwaysAskPolicy object`

                Tool calls require user confirmation before execution.

              - `BetaManagedAgentsAutoPolicy object`

                The server decides each tool call individually: it judges, from the tool, its input, and the session content so far, whether the call is safe to execute or high-risk, and evaluates it to allow when judged safe and to deny when judged high-risk. A call the server cannot reach a judgement on evaluates to ask, or for some causes to deny, for example when the organization is out of credits or has reached a spend limit.

          - `BetaManagedAgentsGrepToolConfigParams object`

            Configuration override for the grep tool.

            - `type: optional "grep"`

            - `name: "grep"`

              Must be "grep".

            - `enabled: optional boolean or null`

              Whether this tool is enabled and available to Claude. Overrides the default_config setting.

            - `permission_policy: optional BetaManagedAgentsAlwaysAllowPolicy or BetaManagedAgentsAlwaysAskPolicy or BetaManagedAgentsAutoPolicy or null`

              Permission policy for this tool. Controls whether tool calls are auto-approved or require confirmation.

              - `BetaManagedAgentsAlwaysAllowPolicy object`

                Tool calls are automatically approved without user confirmation.

              - `BetaManagedAgentsAlwaysAskPolicy object`

                Tool calls require user confirmation before execution.

              - `BetaManagedAgentsAutoPolicy object`

                The server decides each tool call individually: it judges, from the tool, its input, and the session content so far, whether the call is safe to execute or high-risk, and evaluates it to allow when judged safe and to deny when judged high-risk. A call the server cannot reach a judgement on evaluates to ask, or for some causes to deny, for example when the organization is out of credits or has reached a spend limit.

          - `BetaManagedAgentsWebFetchToolConfigParams object`

            Configuration override for the web_fetch tool.

            - `type: optional "web_fetch"`

            - `name: "web_fetch"`

              Must be "web_fetch".

            - `allowed_domains: optional array of string`

              Only fetch URLs whose host is one of these domains or a subdomain of one. Each entry is a plain hostname like "docs.example.com" (no scheme, port, or path). At most 64 entries; an empty list is rejected (omit the field instead). Cannot be combined with blocked_domains.

            - `blocked_domains: optional array of string`

              Never fetch URLs whose host is one of these domains or a subdomain of one. Each entry is a plain hostname like "ads.example.com" (no scheme, port, or path). At most 64 entries; an empty list is rejected (omit the field instead). Cannot be combined with allowed_domains.

            - `enabled: optional boolean or null`

              Whether this tool is enabled and available to Claude. Overrides the default_config setting.

            - `max_content_tokens: optional number or null`

              Maximum number of tokens of fetched text content to include in context per call. Does not apply to binary content such as PDFs.

              format: int32

            - `permission_policy: optional BetaManagedAgentsAlwaysAllowPolicy or BetaManagedAgentsAlwaysAskPolicy or BetaManagedAgentsAutoPolicy or null`

              Permission policy for this tool. Controls whether tool calls are auto-approved or require confirmation.

              - `BetaManagedAgentsAlwaysAllowPolicy object`

                Tool calls are automatically approved without user confirmation.

              - `BetaManagedAgentsAlwaysAskPolicy object`

                Tool calls require user confirmation before execution.

              - `BetaManagedAgentsAutoPolicy object`

                The server decides each tool call individually: it judges, from the tool, its input, and the session content so far, whether the call is safe to execute or high-risk, and evaluates it to allow when judged safe and to deny when judged high-risk. A call the server cannot reach a judgement on evaluates to ask, or for some causes to deny, for example when the organization is out of credits or has reached a spend limit.

            - `url_sources: optional BetaManagedAgentsWebFetchURLSourcesParams or null`

              Which sources contribute URLs the tool may fetch. Omit to allow every source.

              - `client_tool_results: optional BetaManagedAgentsWebFetchURLSourceToolFilterParams or null`

                Which custom tools' results contribute URLs that may be fetched: "all" (the default), "none", or an only or except list. Each name in a list must be a custom tool in the same tools array.

                - `BetaManagedAgentsWebFetchURLSourceShorthand = "all" or "none"`

                  String form of a url_sources value that has no field other than its type: "all" means {"type": "all"} and "none" means {"type": "none"}.

                  - `"all"`

                  - `"none"`

                - `BetaManagedAgentsWebFetchURLSourceToolFilter = BetaManagedAgentsWebFetchURLSourceAll or BetaManagedAgentsWebFetchURLSourceNone or BetaManagedAgentsWebFetchURLSourceOnly or BetaManagedAgentsWebFetchURLSourceExcept`

                  Which tools' results contribute URLs that may be fetched.

                  - `BetaManagedAgentsWebFetchURLSourceAll object`

                    Every URL from this source may be fetched. This is the default.

                    - `type: "all"`

                  - `BetaManagedAgentsWebFetchURLSourceNone object`

                    This source contributes no URLs that may be fetched.

                    - `type: "none"`

                  - `BetaManagedAgentsWebFetchURLSourceOnly object`

                    Only the named tools' results contribute URLs that may be fetched.

                    - `type: "only"`

                    - `tools: array of BetaManagedAgentsWebFetchURLSourceToolReference`

                      The tools whose results contribute. Between 1 and 128 entries, each with a different name. An empty list is rejected; use "none" to allow no tool's results.

                      - `type: "tool_reference"`

                        Must be "tool_reference".

                      - `name: string`

                        Name of the tool. Compared exactly, so upper and lower case letters are different.

                        minLength: 1, maxLength: 128

                  - `BetaManagedAgentsWebFetchURLSourceExcept object`

                    Every tool's results contribute URLs that may be fetched, except the named tools' results.

                    - `type: "except"`

                    - `tools: array of BetaManagedAgentsWebFetchURLSourceToolReference`

                      The tools whose results do not contribute. Between 1 and 128 entries, each with a different name. An empty list is rejected; use "all" to leave out no tool's results.

                      - `type: "tool_reference"`

                        Must be "tool_reference".

                      - `name: string`

                        Name of the tool. Compared exactly, so upper and lower case letters are different.

                        minLength: 1, maxLength: 128

              - `server_tool_results: optional BetaManagedAgentsWebFetchURLSourceToolFilterParams or null`

                Which of the web_search and web_fetch tools' results contribute URLs that may be fetched: "all" (the default), "none", or an only or except list. Each name in a list must be "web_search" or "web_fetch".

              - `user_input: optional BetaManagedAgentsWebFetchURLSourceUserInputParams or null`

                Whether URLs in the text of user messages may be fetched: "all" (the default) or "none".

                - `BetaManagedAgentsWebFetchURLSourceShorthand = "all" or "none"`

                  String form of a url_sources value that has no field other than its type: "all" means {"type": "all"} and "none" means {"type": "none"}.

                - `BetaManagedAgentsWebFetchURLSourceUserInput = BetaManagedAgentsWebFetchURLSourceAll or BetaManagedAgentsWebFetchURLSourceNone`

                  Whether URLs in the text of user messages may be fetched.

                  - `BetaManagedAgentsWebFetchURLSourceAll object`

                    Every URL from this source may be fetched. This is the default.

                  - `BetaManagedAgentsWebFetchURLSourceNone object`

                    This source contributes no URLs that may be fetched.

          - `BetaManagedAgentsWebSearchToolConfigParams object`

            Configuration override for the web_search tool.

            - `type: optional "web_search"`

            - `name: "web_search"`

              Must be "web_search".

            - `allowed_domains: optional array of string`

              Only return search results whose host is one of these domains or a subdomain of one. Each entry is a plain hostname like "docs.example.com" (no scheme or port; an optional path suffix is accepted). At most 64 entries; an empty list is rejected (omit the field instead). Cannot be combined with blocked_domains.

            - `blocked_domains: optional array of string`

              Never return search results whose host is one of these domains or a subdomain of one. Each entry is a plain hostname like "ads.example.com" (no scheme or port; an optional path suffix is accepted). At most 64 entries; an empty list is rejected (omit the field instead). Cannot be combined with allowed_domains.

            - `enabled: optional boolean or null`

              Whether this tool is enabled and available to Claude. Overrides the default_config setting.

            - `permission_policy: optional BetaManagedAgentsAlwaysAllowPolicy or BetaManagedAgentsAlwaysAskPolicy or BetaManagedAgentsAutoPolicy or null`

              Permission policy for this tool. Controls whether tool calls are auto-approved or require confirmation.

              - `BetaManagedAgentsAlwaysAllowPolicy object`

                Tool calls are automatically approved without user confirmation.

              - `BetaManagedAgentsAlwaysAskPolicy object`

                Tool calls require user confirmation before execution.

              - `BetaManagedAgentsAutoPolicy object`

                The server decides each tool call individually: it judges, from the tool, its input, and the session content so far, whether the call is safe to execute or high-risk, and evaluates it to allow when judged safe and to deny when judged high-risk. A call the server cannot reach a judgement on evaluates to ask, or for some causes to deny, for example when the organization is out of credits or has reached a spend limit.

            - `user_location: optional BetaManagedAgentsUserLocation or null`

              Approximate user location for search result localization.

              - `type: "approximate"`

                Location precision. Only "approximate" is supported.

              - `city: optional string or null`

                City name.

                minLength: 1, maxLength: 255

              - `country: optional string or null`

                Two-letter ISO 3166-1 country code, uppercase.

                pattern: ^[A-Z]{2}$

              - `region: optional string or null`

                Region or state name.

                minLength: 1, maxLength: 255

              - `timezone: optional string or null`

                IANA timezone identifier, e.g. "America/Los_Angeles".

                minLength: 1, maxLength: 255

        - `default_config: optional BetaManagedAgentsAgentToolsetDefaultConfigParams or null`

          Default configuration applied to all tools in this set.

          - `enabled: optional boolean or null`

            Whether tools are enabled and available to Claude by default. Defaults to true if not specified.

          - `permission_policy: optional BetaManagedAgentsAlwaysAllowPolicy or BetaManagedAgentsAlwaysAskPolicy or BetaManagedAgentsAutoPolicy or null`

            Default permission policy for tools. Controls whether tool calls are auto-approved or require confirmation.

            - `BetaManagedAgentsAlwaysAllowPolicy object`

              Tool calls are automatically approved without user confirmation.

            - `BetaManagedAgentsAlwaysAskPolicy object`

              Tool calls require user confirmation before execution.

            - `BetaManagedAgentsAutoPolicy object`

              The server decides each tool call individually: it judges, from the tool, its input, and the session content so far, whether the call is safe to execute or high-risk, and evaluates it to allow when judged safe and to deny when judged high-risk. A call the server cannot reach a judgement on evaluates to ask, or for some causes to deny, for example when the organization is out of credits or has reached a spend limit.

      - `BetaManagedAgentsMCPToolsetParams object`

        Configuration for tools from an MCP server defined in `mcp_servers`.

        - `type: "mcp_toolset"`

        - `mcp_server_name: string`

          Name of the MCP server. Must match a server name from the mcp_servers array. 1-255 characters.

          minLength: 1, maxLength: 255

        - `configs: optional array of BetaManagedAgentsMCPToolConfigParams`

          Per-tool configuration overrides.

          - `name: string`

            Name of the MCP tool to configure. 1-128 characters.

            minLength: 1, maxLength: 128

          - `enabled: optional boolean or null`

            Whether this tool is enabled. Overrides the `default_config` setting.

          - `permission_policy: optional BetaManagedAgentsAlwaysAllowPolicy or BetaManagedAgentsAlwaysAskPolicy or BetaManagedAgentsAutoPolicy or null`

            Permission policy for this tool. Overrides the `default_config` setting.

            - `BetaManagedAgentsAlwaysAllowPolicy object`

              Tool calls are automatically approved without user confirmation.

            - `BetaManagedAgentsAlwaysAskPolicy object`

              Tool calls require user confirmation before execution.

            - `BetaManagedAgentsAutoPolicy object`

              The server decides each tool call individually: it judges, from the tool, its input, and the session content so far, whether the call is safe to execute or high-risk, and evaluates it to allow when judged safe and to deny when judged high-risk. A call the server cannot reach a judgement on evaluates to ask, or for some causes to deny, for example when the organization is out of credits or has reached a spend limit.

        - `default_config: optional BetaManagedAgentsMCPToolsetDefaultConfigParams or null`

          Default configuration for all tools from this server.

          - `enabled: optional boolean or null`

            Whether tools are enabled by default. Defaults to true if not specified.

          - `permission_policy: optional BetaManagedAgentsAlwaysAllowPolicy or BetaManagedAgentsAlwaysAskPolicy or BetaManagedAgentsAutoPolicy or null`

            Default permission policy for tools from this server.

            - `BetaManagedAgentsAlwaysAllowPolicy object`

              Tool calls are automatically approved without user confirmation.

            - `BetaManagedAgentsAlwaysAskPolicy object`

              Tool calls require user confirmation before execution.

            - `BetaManagedAgentsAutoPolicy object`

              The server decides each tool call individually: it judges, from the tool, its input, and the session content so far, whether the call is safe to execute or high-risk, and evaluates it to allow when judged safe and to deny when judged high-risk. A call the server cannot reach a judgement on evaluates to ask, or for some causes to deny, for example when the organization is out of credits or has reached a spend limit.

      - `BetaManagedAgentsCustomToolParams object`

        A custom tool that the API client runs rather than the agent. Calls reach the client as `agent.custom_tool_use` events, and each event says what the client does next. The tool's `permission_policy` sets how the server decides each call: it allows the call (`always_allow`), asks for a `user.tool_confirmation` first (`always_ask`), or judges each call and can allow it, ask or refuse it (`auto`).

        - `type: "custom"`

        - `description: string`

          Description of what the tool does, shown to the agent to help it decide when to use the tool.

          minLength: 1

        - `input_schema: BetaManagedAgentsCustomToolInputSchema`

          JSON Schema defining the expected input parameters for the tool.

          - `type: "object"`

          - `properties: optional map[unknown] or null`

          - `required: optional array of string or null`

        - `name: string`

          Unique name for the tool. 1-128 characters; letters, digits, underscores, and hyphens.

          minLength: 1, maxLength: 128, pattern: ^[a-zA-Z0-9_-]{1,128}$

        - `permission_policy: optional BetaManagedAgentsAlwaysAllowPolicy or BetaManagedAgentsAlwaysAskPolicy or BetaManagedAgentsAutoPolicy or null`

          Permission policy for this tool, evaluated by the server for each call. The decision is in `evaluated_permission` on the call's `agent.custom_tool_use` event. On allow the client runs the tool and sends `user.custom_tool_result`. On ask the client first answers with `user.tool_confirmation` naming the event id and, if it allowed the call, runs the tool and sends `user.custom_tool_result` for the same id. On deny the client does not run the tool: the server closes the call with an error result itself, any result the client sends for that id has no effect, and the agent continues. Defaults to always_allow.

          - `BetaManagedAgentsAlwaysAllowPolicy object`

            Tool calls are automatically approved without user confirmation.

          - `BetaManagedAgentsAlwaysAskPolicy object`

            Tool calls require user confirmation before execution.

          - `BetaManagedAgentsAutoPolicy object`

            The server decides each tool call individually: it judges, from the tool, its input, and the session content so far, whether the call is safe to execute or high-risk, and evaluates it to allow when judged safe and to deny when judged high-risk. A call the server cannot reach a judgement on evaluates to ask, or for some causes to deny, for example when the organization is out of credits or has reached a spend limit.

      - `BetaManagedAgentsMemoryToolset20261030Params object`

        Gives an agent the memory tools, through which it reads and writes the memory stores attached to its session. An entry with `type` alone enables every memory tool with `always_allow`.

        A thread is offered a memory tool only if its own agent's entry enables it and the session has a `memory_store` resource. A writing tool also needs a store attached `read_write`.

        - `type: "memory_toolset_20261030"`

        - `configs: optional array of BetaManagedAgentsMemoryToolConfigParams or null`

          Per-tool configuration overrides. Null is treated as an empty array.

          - `type: optional BetaManagedAgentsMemoryToolName`

            Optional. Must equal `name`.

            - `"memory_list"`

            - `"memory_read"`

            - `"memory_search"`

            - `"memory_write"`

            - `"memory_str_replace"`

            - `"memory_append"`

            - `"memory_delete"`

          - `name: BetaManagedAgentsMemoryToolName`

            The memory tool this entry configures. At most one entry per tool.

          - `enabled: optional boolean or null`

            Whether this tool is enabled and available to Claude. Overrides the default_config setting.

          - `permission_policy: optional BetaManagedAgentsAlwaysAllowPolicy or BetaManagedAgentsAlwaysAskPolicy or BetaManagedAgentsAutoPolicy or null`

            Permission policy for this tool. Overrides the default_config setting.

            - `BetaManagedAgentsAlwaysAllowPolicy object`

              Tool calls are automatically approved without user confirmation.

            - `BetaManagedAgentsAlwaysAskPolicy object`

              Tool calls require user confirmation before execution.

            - `BetaManagedAgentsAutoPolicy object`

              The server decides each tool call individually: it judges, from the tool, its input, and the session content so far, whether the call is safe to execute or high-risk, and evaluates it to allow when judged safe and to deny when judged high-risk. A call the server cannot reach a judgement on evaluates to ask, or for some causes to deny, for example when the organization is out of credits or has reached a spend limit.

        - `default_config: optional BetaManagedAgentsAgentToolsetDefaultConfigParams or null`

          Default configuration applied to all tools in this set. Defaults: `enabled` true, `permission_policy` `always_allow`.

    - `version: optional number or null`

      The specific `agent` version to use. Omit, or send null, to use the latest version.

      format: int32

- `environment_id: string`

  ARN of the sandbox where the session's built-in tools run. Up to 2048 printable ASCII characters, with no space and no `#`.

  maxLength: 2048, pattern: ^arn:[!-"$-~]*$

- `budget: optional BetaManagedAgentsBudgetLimit`

  Enforced spend ceiling for the session. Omit to create an uncapped session. Every model the session can run (the agent's model and the model of each agent in its `multiagent` roster) must have a list price, or the request fails with a 400 error. If the service does not support this field, the request fails with a 400 error that names `budget`, and the session is not created. A retry does not help. A session created without this field has no spend ceiling, so send the request again without it only if you accept that.

  - `type: "limit"`

  - `max_list_cost: BetaMonetaryAmount`

    Maximum list cost the session may accrue. List price is used regardless of any negotiated discount, so the cap fires at or before the actual charge.

    - `amount: string`

      Amount in minor units of the currency, as an integer decimal string with no leading zeros: "2500" is $25.00 and "50" is fifty cents. A string rather than a number so no float rounding is ever applied.

      maxLength: 19, pattern: ^(0|[1-9]\d*)$

    - `currency: BetaCurrency`

      Uppercase ISO-4217 currency code. `USD` is the only currency currently supported; the accepted set is closed and grows only when a new currency is priced.

- `execution_identity: optional BetaManagedAgentsBedrockExecutionIdentityParams`

  The IAM role that the session runs as, in your account, as an object: `{"type": "aws_role", "role_arn": "<role ARN>"}`. It is not the execution role of the sandbox that `environment_id` names. `role_arn` is the older name for this field. New code uses this field. A request with both fails with a 400 error. If the agent has a list of allowed roles, which no response shows, the role must be in that list, also when the session takes the agent's role, or the request fails with a 400 error. If that happens, use a new agent, which has no list.

  If you sign in as an IAM role, name the role here. If you leave out this field and `role_arn`, Amazon Bedrock can add a role, the session can take the agent's `execution_identity`, or the request can fail with a 400 error. To be sure of the role, name it.

  If you signed in through an identity provider (`person_actor`), you cannot name a role: a request that holds this field or `role_arn` fails. Amazon Bedrock can also refuse every agent operation, such as create agent and list agents. Leave out this field and `role_arn`, and send in `agent` only the ID of an agent that has an `execution_identity`. Only a caller that signs in as an IAM role can create that agent and give you its ID. The session runs as the agent's role. A create-session request on an agent with no role fails with a 400 error.

  - `BetaManagedAgentsAWSRoleExecutionIdentityParams object`

    An AWS IAM role principal.

    - `type: "aws_role"`

    - `role_arn: string`

      The IAM role's ARN, e.g. "arn:aws:iam::123456789012:role/my-agent-runner". Maximum 2048 characters.

      maxLength: 2048, pattern: ^arn:aws(-[a-z]+)*:iam::[0-9]{12}:role/[\w+=,.@/-]+$

- `initial_events: optional array of BetaManagedAgentsBedrockSessionInitialEventParams or null`

  Initial events to send to the `session` at creation, processed in order. Supports only `user.message` events. Maximum 50 events. Null is treated as absent.

  - `BetaManagedAgentsBedrockUserMessageEventParams object`

    Parameters for sending a user message to the session.

    - `type: "user.message"`

    - `content: array of BetaManagedAgentsBedrockUserContentBlock`

      Array of content blocks for the user message.

      - `BetaManagedAgentsTextBlock object`

        Regular text content.

        - `type: "text"`

        - `text: string`

          The text content.

          minLength: 1

      - `BetaManagedAgentsBedrockImageBlock object`

        Image content, specified directly as base64 data. Amazon Bedrock does not take an image by URL or by file ID.

        - `type: "image"`

        - `source: BetaManagedAgentsBedrockImageSource`

          The source of the image data.

          - `BetaManagedAgentsBase64ImageSource object`

            Base64-encoded image data.

            - `type: "base64"`

            - `data: string`

              Base64-encoded image data.

              minLength: 1

            - `media_type: string`

              MIME type of the image (e.g., "image/png", "image/jpeg", "image/gif", "image/webp").

              minLength: 1

      - `BetaManagedAgentsBedrockDocumentBlock object`

        Document content, specified directly as base64 data or as text. Amazon Bedrock does not take a document by URL or by file ID. A base64 document must be a PDF, with `media_type` set to `application/pdf`.

        - `type: "document"`

        - `source: BetaManagedAgentsBedrockDocumentSource`

          The source of the document data.

          - `BetaManagedAgentsBase64DocumentSource object`

            Base64-encoded document data.

            - `type: "base64"`

            - `data: string`

              Base64-encoded document data.

              minLength: 1

            - `media_type: string`

              MIME type of the document (e.g., "application/pdf").

              minLength: 1

          - `BetaManagedAgentsPlainTextDocumentSource object`

            Plain text document content.

            - `type: "text"`

            - `data: string`

              The plain text content.

              minLength: 1

            - `media_type: "text/plain"`

              MIME type of the text content. Must be "text/plain".

        - `context: optional string or null`

          Additional context about the document for the model.

        - `title: optional string or null`

          The title of the document.

- `metadata: optional map[string]`

  Arbitrary key-value metadata attached to the session. Maximum 16 pairs, keys up to 64 chars, values up to 512 chars.

- `resources: optional array of BetaManagedAgentsBedrockSessionResourceParams or null`

  Resources for the session's sandbox. Maximum 8 `memory_store` entries, and 20 of the other types together. Null is treated as absent.

  - `BetaManagedAgentsMemoryStoreResourceParam object`

    Parameters for attaching a memory store to an agent session.

    - `type: "memory_store"`

    - `memory_store_id: string`

      The memory store ID (memstore_...). Must belong to the caller's organization and workspace.

      pattern: ^memstore_[a-zA-Z0-9_]+$

    - `access: optional "read_write" or "read_only" or null`

      Access mode for the mounted store. Defaults to read_write. read_only mounts the store as a read-only filesystem.

      - `"read_write"`

      - `"read_only"`

    - `instructions: optional string or null`

      Per-attachment guidance for the agent on how to use this store. Rendered into the memory section of the system prompt. Max 4096 chars.

      maxLength: 4096

  - `BetaManagedAgentsS3MountResourceParams object`

    An S3 folder to mount into the session's sandbox. It is mounted each time the sandbox starts. If S3 folders and files are not turned on for your account, the create-session request fails with a 400 error: ask your AWS contact. The session's `environment_id` must name an AgentCore Runtime on platform version V2, or an endpoint of one, and that runtime's image must be able to mount S3 folders (the Claude Managed Agents for Amazon Bedrock guide shows how to build one). Otherwise the create-session request fails with a 400 error, or every start of the sandbox fails with `s3_mount_error`. The session's agent must have the `read` tool enabled.

    - `type: "s3_mount"`

    - `mount_as: "read_write" or "read_only"`

      The mode the folder is mounted in each time the sandbox starts. Required, so no folder starts writable unless you ask for it. In a `read_write` folder a tool can create, replace and delete files, but cannot append to or rename them. A save that appends, renames or changes a file in place fails and can leave the file empty, so a tool should build the file elsewhere and copy it in.

      This is only the starting mode. Code in the sandbox may be able to mount the folder again in the other mode, and can call S3 directly as the execution role of the sandbox that `environment_id` names. That role is not the one in `execution_identity`. To keep a folder read-only, give the sandbox's execution role no write access to it.

      In either mode, the sandbox's execution role must be able to list and read the folder. A folder that it can write but not read can mount while it is empty, and then fail at every start with `s3_access_denied_error` once it holds a file.

      - `"read_write"`

      - `"read_only"`

    - `mount_path: string`

      Where the folder is mounted in the sandbox: a path under `/mnt/` of letters, digits, `.`, `_`, `-` and `/`, with no empty, "." or ".." segment and no trailing `/`. Up to 1024 characters, and up to 255 characters in each segment. A segment is the text between two `/`, or the text after the last `/`. Not `/mnt/workspace` or anything under it.

      maxLength: 1024, pattern: ^/mnt(/[A-Za-z0-9._-]+)+$

    - `region: string`

      AWS Region of the bucket, such as `us-east-1`.

      minLength: 1, maxLength: 32, pattern: ^[a-z]{2}(-[a-z]+)+-[0-9]+$

    - `s3_uri: string`

      The S3 folder, as `s3://bucket/folder/` with one or more folder names. Up to 1024 characters, with any `{session_id}` filled in. The bucket must be a general purpose bucket. Use the bucket's name, not an access point alias. A folder name can be the template variable `{session_id}`. Send those characters as written: the service replaces them with the session's ID when the session is created.

      maxLength: 1024, pattern: ^s3://[a-z0-9][a-z0-9.-]{1,61}[a-z0-9](/(\{session_id\}|[A-Za-z0-9][A-Za-z0-9._-]{0,254}))+/?$

    - `description: optional string or null`

      What the folder holds. Given to the model as context. Up to 1024 characters.

      maxLength: 1024

    - `instructions: optional string or null`

      How the agent should use the folder. Given to the model as context. Up to 4096 characters.

      maxLength: 4096

    - `is_output: optional boolean or null`

      Whether the agent writes finished work here. If true, the model is told to put finished work there. Defaults to false, which null also selects. Needs `mount_as` to be `read_write`.

  - `BetaManagedAgentsS3ObjectResourceParams object`

    One S3 object to copy into the session's sandbox. It is copied when the sandbox first starts, and again at a later start only if the copy is gone. To keep a changed file, have the agent save it in an `s3_mount` folder mounted `read_write`. An object can be up to 100 MB, and the objects of one session up to 250 MB in all, where 1 MB is 1,000,000 bytes. If S3 folders and files are not turned on for your account, the create-session request fails with a 400 error: ask your AWS contact. The session's `environment_id` must name an AgentCore Runtime on platform version V2, or an endpoint of one, and that runtime's image must support S3 folders and files (the Claude Managed Agents for Amazon Bedrock guide shows how to build one). Otherwise the create-session request fails with a 400 error, or every start of the sandbox fails with `s3_copy_error`. The session's agent must have the `read` tool enabled. The sandbox's execution role must be able to read the object. That role is not the one in `execution_identity`.

    - `type: "s3_object"`

    - `mount_path: string`

      Full path of the copied file, its name included: a path under `/mnt/` of letters, digits, `.`, `_`, `-` and `/`, with no empty, "." or ".." segment and no trailing `/`. Up to 1024 characters, and up to 255 characters in each segment. A segment is the text between two `/`, or the text after the last `/`. Not `/mnt/workspace` itself; a path under it is accepted. The copy fails with `s3_copy_error` if the session's tools cannot write there, so use a path they can write to, such as one under `/mnt/workspace`. It fails with `mount_path_conflict_error` if the path is on storage shared between sessions.

      maxLength: 1024, pattern: ^/mnt(/[A-Za-z0-9._-]+)+$

    - `region: string`

      AWS Region of the bucket, such as `us-east-1`.

      minLength: 1, maxLength: 32, pattern: ^[a-z]{2}(-[a-z]+)+-[0-9]+$

    - `s3_uri: string`

      The S3 object, as `s3://bucket/name` or `s3://bucket/folder/name`, with no trailing `/`. Up to 1024 bytes in total, with any `{session_id}` filled in, and up to 255 bytes in each name after the bucket. The bucket must be a general purpose bucket. Use the bucket's name, not an access point alias.

      Each folder name must begin with an ASCII letter or digit and hold only ASCII letters, digits, `.`, `_` and `-`.

      The object's own name is accepted if it follows the same rule. Other names can fail with a 400 error, as `Q3 report.xlsx` does, and a retry does not help. Copy the object to a name that follows the rule, and send that name. For more on object names, see the Claude Managed Agents for Amazon Bedrock guide.

      Any name after the bucket can instead be exactly the template variable `{session_id}`, with no other text in that name. Send those characters as written: the service replaces them with the session's ID when the session is created.

      maxLength: 1024, pattern: ^s3://[a-z0-9][a-z0-9.-]{1,61}[a-z0-9]/((\{session_id\}|[A-Za-z0-9][A-Za-z0-9._-]{0,254})/)*(\{session_id\}|[^\x00-\x20\x22-\x25\x2A\x2D\x2F\x3C\x3E\x3F\x5B-\x5E\x60\x7B-\x9F][^\x00-\x1F\x22-\x25\x2A\x2F\x3C\x3E\x3F\x5B-\x5E\x60\x7B-\x9F]{0,254})$

    - `description: optional string or null`

      What the file holds. Given to the model as context. Up to 1024 characters.

      maxLength: 1024

    - `instructions: optional string or null`

      How the agent should use the file. Given to the model as context. Up to 4096 characters.

      maxLength: 4096

  - `BetaManagedAgentsSandboxPathResourceParams object`

    A folder or file that the session's sandbox already holds. Nothing is mounted, and the path is not checked to exist. The session's agent must have the `read` tool enabled.

    - `type: "sandbox_path"`

    - `path: string`

      Absolute path of the folder or file. Up to 1024 printable ASCII characters, with no ".." segment and no template variable.

      minLength: 1, maxLength: 1024, pattern: ^/[\x20-\x7E]*$

    - `description: optional string or null`

      What the path holds. Given to the model as context. Up to 1024 characters.

      maxLength: 1024

    - `instructions: optional string or null`

      How the agent should use the path. Given to the model as context. Up to 4096 characters.

      maxLength: 4096

    - `is_output: optional boolean or null`

      Whether the agent writes finished work here. If true, the model is told to put finished work there. Defaults to false, which null also selects.

- `role_arn: optional string`

  IAM role the session runs as, in your account. Up to 2048 characters. This is the older name for `execution_identity`, and every rule in that field's text applies to it. A request with both fields fails with a 400 error. An empty string does not leave this field out: the request fails with a 400 error.

  maxLength: 2048, pattern: ^arn:[!-9;-~]+:iam::[!-9;-~]+:role/[!-~]+$

- `title: optional string or null`

  Human-readable session title.

  maxLength: 500

- `working_directory: optional string or null`

  Absolute path in the sandbox where the session's built-in tools start. Up to 1024 printable ASCII characters, with no ".." segment. Defaults to `/mnt/workspace`, which null and an empty string also select.

  maxLength: 1024, pattern: ^(/[ -~]*)?$

## Returns

- `BetaManagedAgentsBedrockSession object`

  A Managed Agents `session` on Amazon Bedrock.

  - `type: "session"`

  - `id: string`

    Unique identifier of the session.

    maxLength: 64, pattern: ^sesn_(local_)?01[1-9A-HJ-NP-Za-km-z]{22,}$

  - `agent: BetaManagedAgentsBedrockSessionAgent`

    The session's copy of its agent.

    - `type: "agent"`

    - `id: string`

      Unique identifier of the agent.

    - `description: string or null`

      Description of what the agent does. Null if unset.

    - `mcp_servers: array of BetaManagedAgentsGatewayMCPServer`

      MCP servers the agent connects to.

      - `BetaManagedAgentsAWSAgentCoreGatewayMCPServer object`

        MCP server connection through an Amazon Bedrock AgentCore gateway as returned in API responses.

        - `type: "aws_agentcore_gateway"`

        - `gateway_arn: string`

          ARN of the gateway.

        - `name: string`

          Unique name of this server, referenced by mcp_toolset configurations.

    - `model: BetaManagedAgentsModelConfig`

      Model the agent uses.

      - `id: BetaManagedAgentsModel`

        The model that will power your agent.

        See [models](https://docs.anthropic.com/en/docs/models-overview) for additional details and options.

        - `"claude-opus-5-6"`

          Powerful intelligence for coding, knowledge work, and long-running agents

        - `"claude-sonnet-5-6"`

          Efficient model for coding and agents

        - `"claude-fable-5-2"`

          Built for the most ambitious work in coding, enterprise workflows, and the sciences

        - `"claude-haiku-5-5"`

          Fastest model for high-volume, real-time tasks

        - `"claude-sonnet-5-5"`

          Efficient model for coding and agents

        - `"claude-opus-5-5"`

          Powerful intelligence for coding, knowledge work, and long-running agents

        - `"claude-fable-5-1"`

          Frontier intelligence for ambitious tasks across coding, scientific discovery, and enterprise workflows

        - `"claude-sonnet-5"`

          Efficient model for coding and agents

        - `"claude-fable-5"`

          Next generation of intelligence for the hardest knowledge work and coding problems

        - `"claude-opus-5"`

          Powerful intelligence for long-running agents and coding

        - `"claude-opus-4-8"`

          Powerful intelligence for long-running agents and coding

        - `"claude-opus-4-7"`

          Powerful intelligence for long-running agents and coding

        - `"claude-opus-4-6"`

          Powerful intelligence for long-running agents and coding

        - `"claude-sonnet-4-6"`

          Best combination of speed and intelligence

        - `"claude-haiku-4-5"`

        - `"claude-haiku-4-5-20251001"`

        - `"claude-opus-4-5"`

          **Deprecated**: Will reach end-of-life on January 22, 2027. Please migrate to claude-opus-5-5. Visit https://docs.anthropic.com/en/docs/resources/model-deprecations for more information.

          Powerful intelligence for long-running agents and coding

        - `"claude-opus-4-5-20251101"`

          **Deprecated**: Will reach end-of-life on January 22, 2027. Please migrate to claude-opus-5-5. Visit https://docs.anthropic.com/en/docs/resources/model-deprecations for more information.

          Powerful intelligence for long-running agents and coding

        - `string`

      - `effort: optional BetaManagedAgentsEffortLow or BetaManagedAgentsEffortMedium or BetaManagedAgentsEffortHigh or 2 more`

        How hard Claude works on each inference call. One of `low`, `medium`, `high`, `xhigh`, `max`. Always present; resolved to the per-model default at save time when not supplied.

        - `BetaManagedAgentsEffortLow object`

          Low effort. Favors latency over reasoning depth.

          - `type: "low"`

        - `BetaManagedAgentsEffortMedium object`

          Medium effort. Balances latency and reasoning depth.

          - `type: "medium"`

        - `BetaManagedAgentsEffortHigh object`

          High effort. Favors reasoning depth.

          - `type: "high"`

        - `BetaManagedAgentsEffortXHigh object`

          Extra-high effort. Not all models accept this level.

          - `type: "xhigh"`

        - `BetaManagedAgentsEffortMax object`

          Maximum effort. Favors reasoning depth over latency.

          - `type: "max"`

      - `inference_geo: optional string`

        Geographic region for model inference. When unset, requests fall through to the workspace's default_inference_geo.

      - `speed: optional "standard" or "fast"`

        Inference speed mode. `fast` provides significantly faster output token generation at premium pricing. Defaults to `standard`. Not all models support `fast`; invalid combinations are rejected at create time.

        - `"standard"`

        - `"fast"`

    - `multiagent: BetaManagedAgentsBedrockSessionMultiagent or null`

      Resolved multiagent orchestration configuration. Null when the agent is single-threaded.

      - `BetaManagedAgentsBedrockSessionMultiagentCoordinator object`

        Resolved coordinator topology with full agent definitions for each roster member.

        - `type: "coordinator"`

        - `agents: array of BetaManagedAgentsBedrockSessionRosterEntry`

          Full `agent` definitions the coordinator may spawn as session threads.

          - `BetaManagedAgentsBedrockSessionThreadAgent object`

            Resolved `agent` definition for a single `session_thread` on Amazon Bedrock. Snapshot of the agent at thread creation time. The multiagent roster is not repeated here; read it from the session's `agent`.

            - `type: "agent"`

            - `id: string`

              Unique identifier of the agent.

            - `description: string or null`

              Description of what the agent does. Null if unset.

            - `mcp_servers: array of BetaManagedAgentsGatewayMCPServer`

              MCP servers the agent connects to.

              - `BetaManagedAgentsAWSAgentCoreGatewayMCPServer object`

                MCP server connection through an Amazon Bedrock AgentCore gateway as returned in API responses.

            - `model: BetaManagedAgentsModelConfig`

              Model the agent uses.

            - `name: string`

              Human-readable name of the agent.

            - `skills: array of BetaManagedAgentsSandboxSkill`

              Folders of skills available to the agent, with `{session_id}` filled in.

              - `BetaManagedAgentsSandboxPathSkill object`

                A folder in the session's sandbox that contains skills, as returned in API responses.

                - `type: "sandbox_path"`

                - `path: string`

                  Absolute path of the folder.

              - `BetaManagedAgentsS3MountSkill object`

                An S3 folder that contains skills, as returned in API responses.

                - `type: "s3_mount"`

                - `mount_path: string`

                  Where the folder is mounted in the sandbox.

                - `region: string`

                  AWS Region of the bucket.

                - `s3_uri: string`

                  The S3 folder, with exactly one trailing `/`. `{session_id}` is returned as written.

            - `system: string or null`

              System prompt. Null if unset.

            - `tools: array of BetaManagedAgentsBedrockAgentTool`

              Tool configurations available to the agent.

              - `BetaManagedAgentsAgentToolset20260401 object`

                - `type: "agent_toolset_20260401"`

                - `configs: array of BetaManagedAgentsAgentToolConfig`

                  - `BetaManagedAgentsBashToolConfig object`

                    Configuration for the bash tool.

                    - `type: "bash"`

                    - `enabled: boolean`

                    - `name: "bash"`

                    - `permission_policy: BetaManagedAgentsAlwaysAllowPolicy or BetaManagedAgentsAlwaysAskPolicy or BetaManagedAgentsAutoPolicy`

                      Permission policy for tool execution.

                      - `BetaManagedAgentsAlwaysAllowPolicy object`

                        Tool calls are automatically approved without user confirmation.

                        - `type: "always_allow"`

                      - `BetaManagedAgentsAlwaysAskPolicy object`

                        Tool calls require user confirmation before execution.

                        - `type: "always_ask"`

                      - `BetaManagedAgentsAutoPolicy object`

                        The server decides each tool call individually: it judges, from the tool, its input, and the session content so far, whether the call is safe to execute or high-risk, and evaluates it to allow when judged safe and to deny when judged high-risk. A call the server cannot reach a judgement on evaluates to ask, or for some causes to deny, for example when the organization is out of credits or has reached a spend limit.

                        - `type: "auto"`

                  - `BetaManagedAgentsEditToolConfig object`

                    Configuration for the edit tool.

                    - `type: "edit"`

                    - `enabled: boolean`

                    - `name: "edit"`

                    - `permission_policy: BetaManagedAgentsAlwaysAllowPolicy or BetaManagedAgentsAlwaysAskPolicy or BetaManagedAgentsAutoPolicy`

                      Permission policy for tool execution.

                      - `BetaManagedAgentsAlwaysAllowPolicy object`

                        Tool calls are automatically approved without user confirmation.

                      - `BetaManagedAgentsAlwaysAskPolicy object`

                        Tool calls require user confirmation before execution.

                      - `BetaManagedAgentsAutoPolicy object`

                        The server decides each tool call individually: it judges, from the tool, its input, and the session content so far, whether the call is safe to execute or high-risk, and evaluates it to allow when judged safe and to deny when judged high-risk. A call the server cannot reach a judgement on evaluates to ask, or for some causes to deny, for example when the organization is out of credits or has reached a spend limit.

                  - `BetaManagedAgentsReadToolConfig object`

                    Configuration for the read tool.

                    - `type: "read"`

                    - `enabled: boolean`

                    - `name: "read"`

                    - `permission_policy: BetaManagedAgentsAlwaysAllowPolicy or BetaManagedAgentsAlwaysAskPolicy or BetaManagedAgentsAutoPolicy`

                      Permission policy for tool execution.

                      - `BetaManagedAgentsAlwaysAllowPolicy object`

                        Tool calls are automatically approved without user confirmation.

                      - `BetaManagedAgentsAlwaysAskPolicy object`

                        Tool calls require user confirmation before execution.

                      - `BetaManagedAgentsAutoPolicy object`

                        The server decides each tool call individually: it judges, from the tool, its input, and the session content so far, whether the call is safe to execute or high-risk, and evaluates it to allow when judged safe and to deny when judged high-risk. A call the server cannot reach a judgement on evaluates to ask, or for some causes to deny, for example when the organization is out of credits or has reached a spend limit.

                  - `BetaManagedAgentsWriteToolConfig object`

                    Configuration for the write tool.

                    - `type: "write"`

                    - `enabled: boolean`

                    - `name: "write"`

                    - `permission_policy: BetaManagedAgentsAlwaysAllowPolicy or BetaManagedAgentsAlwaysAskPolicy or BetaManagedAgentsAutoPolicy`

                      Permission policy for tool execution.

                      - `BetaManagedAgentsAlwaysAllowPolicy object`

                        Tool calls are automatically approved without user confirmation.

                      - `BetaManagedAgentsAlwaysAskPolicy object`

                        Tool calls require user confirmation before execution.

                      - `BetaManagedAgentsAutoPolicy object`

                        The server decides each tool call individually: it judges, from the tool, its input, and the session content so far, whether the call is safe to execute or high-risk, and evaluates it to allow when judged safe and to deny when judged high-risk. A call the server cannot reach a judgement on evaluates to ask, or for some causes to deny, for example when the organization is out of credits or has reached a spend limit.

                  - `BetaManagedAgentsGlobToolConfig object`

                    Configuration for the glob tool.

                    - `type: "glob"`

                    - `enabled: boolean`

                    - `name: "glob"`

                    - `permission_policy: BetaManagedAgentsAlwaysAllowPolicy or BetaManagedAgentsAlwaysAskPolicy or BetaManagedAgentsAutoPolicy`

                      Permission policy for tool execution.

                      - `BetaManagedAgentsAlwaysAllowPolicy object`

                        Tool calls are automatically approved without user confirmation.

                      - `BetaManagedAgentsAlwaysAskPolicy object`

                        Tool calls require user confirmation before execution.

                      - `BetaManagedAgentsAutoPolicy object`

                        The server decides each tool call individually: it judges, from the tool, its input, and the session content so far, whether the call is safe to execute or high-risk, and evaluates it to allow when judged safe and to deny when judged high-risk. A call the server cannot reach a judgement on evaluates to ask, or for some causes to deny, for example when the organization is out of credits or has reached a spend limit.

                  - `BetaManagedAgentsGrepToolConfig object`

                    Configuration for the grep tool.

                    - `type: "grep"`

                    - `enabled: boolean`

                    - `name: "grep"`

                    - `permission_policy: BetaManagedAgentsAlwaysAllowPolicy or BetaManagedAgentsAlwaysAskPolicy or BetaManagedAgentsAutoPolicy`

                      Permission policy for tool execution.

                      - `BetaManagedAgentsAlwaysAllowPolicy object`

                        Tool calls are automatically approved without user confirmation.

                      - `BetaManagedAgentsAlwaysAskPolicy object`

                        Tool calls require user confirmation before execution.

                      - `BetaManagedAgentsAutoPolicy object`

                        The server decides each tool call individually: it judges, from the tool, its input, and the session content so far, whether the call is safe to execute or high-risk, and evaluates it to allow when judged safe and to deny when judged high-risk. A call the server cannot reach a judgement on evaluates to ask, or for some causes to deny, for example when the organization is out of credits or has reached a spend limit.

                  - `BetaManagedAgentsWebFetchToolConfig object`

                    Configuration for the web_fetch tool.

                    - `type: "web_fetch"`

                    - `enabled: boolean`

                    - `name: "web_fetch"`

                    - `permission_policy: BetaManagedAgentsAlwaysAllowPolicy or BetaManagedAgentsAlwaysAskPolicy or BetaManagedAgentsAutoPolicy`

                      Permission policy for tool execution.

                      - `BetaManagedAgentsAlwaysAllowPolicy object`

                        Tool calls are automatically approved without user confirmation.

                      - `BetaManagedAgentsAlwaysAskPolicy object`

                        Tool calls require user confirmation before execution.

                      - `BetaManagedAgentsAutoPolicy object`

                        The server decides each tool call individually: it judges, from the tool, its input, and the session content so far, whether the call is safe to execute or high-risk, and evaluates it to allow when judged safe and to deny when judged high-risk. A call the server cannot reach a judgement on evaluates to ask, or for some causes to deny, for example when the organization is out of credits or has reached a spend limit.

                    - `url_sources: BetaManagedAgentsWebFetchURLSources or null`

                      Which sources contribute URLs the tool may fetch, always in the object form. Null when not set, which allows every source.

                      - `client_tool_results: BetaManagedAgentsWebFetchURLSourceToolFilter or null`

                        Which custom tools' results contribute URLs that may be fetched. Null when not set, which allows every custom tool's results.

                        - `BetaManagedAgentsWebFetchURLSourceAll object`

                          Every URL from this source may be fetched. This is the default.

                          - `type: "all"`

                        - `BetaManagedAgentsWebFetchURLSourceNone object`

                          This source contributes no URLs that may be fetched.

                          - `type: "none"`

                        - `BetaManagedAgentsWebFetchURLSourceOnly object`

                          Only the named tools' results contribute URLs that may be fetched.

                          - `type: "only"`

                          - `tools: array of BetaManagedAgentsWebFetchURLSourceToolReference`

                            The tools whose results contribute. Between 1 and 128 entries, each with a different name. An empty list is rejected; use "none" to allow no tool's results.

                            - `type: "tool_reference"`

                              Must be "tool_reference".

                            - `name: string`

                              Name of the tool. Compared exactly, so upper and lower case letters are different.

                              minLength: 1, maxLength: 128

                        - `BetaManagedAgentsWebFetchURLSourceExcept object`

                          Every tool's results contribute URLs that may be fetched, except the named tools' results.

                          - `type: "except"`

                          - `tools: array of BetaManagedAgentsWebFetchURLSourceToolReference`

                            The tools whose results do not contribute. Between 1 and 128 entries, each with a different name. An empty list is rejected; use "all" to leave out no tool's results.

                            - `type: "tool_reference"`

                              Must be "tool_reference".

                            - `name: string`

                              Name of the tool. Compared exactly, so upper and lower case letters are different.

                              minLength: 1, maxLength: 128

                      - `server_tool_results: BetaManagedAgentsWebFetchURLSourceToolFilter or null`

                        Which of the web_search and web_fetch tools' results contribute URLs that may be fetched. Null when not set, which allows both.

                      - `user_input: BetaManagedAgentsWebFetchURLSourceUserInput or null`

                        Whether URLs in the text of user messages may be fetched. Null when not set, which allows them.

                        - `BetaManagedAgentsWebFetchURLSourceAll object`

                          Every URL from this source may be fetched. This is the default.

                        - `BetaManagedAgentsWebFetchURLSourceNone object`

                          This source contributes no URLs that may be fetched.

                    - `allowed_domains: optional array of string`

                    - `blocked_domains: optional array of string`

                    - `max_content_tokens: optional number or null`

                      format: int32

                  - `BetaManagedAgentsWebSearchToolConfig object`

                    Configuration for the web_search tool.

                    - `type: "web_search"`

                    - `enabled: boolean`

                    - `name: "web_search"`

                    - `permission_policy: BetaManagedAgentsAlwaysAllowPolicy or BetaManagedAgentsAlwaysAskPolicy or BetaManagedAgentsAutoPolicy`

                      Permission policy for tool execution.

                      - `BetaManagedAgentsAlwaysAllowPolicy object`

                        Tool calls are automatically approved without user confirmation.

                      - `BetaManagedAgentsAlwaysAskPolicy object`

                        Tool calls require user confirmation before execution.

                      - `BetaManagedAgentsAutoPolicy object`

                        The server decides each tool call individually: it judges, from the tool, its input, and the session content so far, whether the call is safe to execute or high-risk, and evaluates it to allow when judged safe and to deny when judged high-risk. A call the server cannot reach a judgement on evaluates to ask, or for some causes to deny, for example when the organization is out of credits or has reached a spend limit.

                    - `allowed_domains: optional array of string`

                    - `blocked_domains: optional array of string`

                    - `user_location: optional BetaManagedAgentsUserLocation or null`

                      Approximate user location for search result localization.

                      - `type: "approximate"`

                        Location precision. Only "approximate" is supported.

                      - `city: optional string or null`

                        City name.

                        minLength: 1, maxLength: 255

                      - `country: optional string or null`

                        Two-letter ISO 3166-1 country code, uppercase.

                        pattern: ^[A-Z]{2}$

                      - `region: optional string or null`

                        Region or state name.

                        minLength: 1, maxLength: 255

                      - `timezone: optional string or null`

                        IANA timezone identifier, e.g. "America/Los_Angeles".

                        minLength: 1, maxLength: 255

                - `default_config: BetaManagedAgentsAgentToolsetDefaultConfig`

                  Resolved default configuration for agent tools.

                  - `enabled: boolean`

                  - `permission_policy: BetaManagedAgentsAlwaysAllowPolicy or BetaManagedAgentsAlwaysAskPolicy or BetaManagedAgentsAutoPolicy`

                    Permission policy for tool execution.

                    - `BetaManagedAgentsAlwaysAllowPolicy object`

                      Tool calls are automatically approved without user confirmation.

                    - `BetaManagedAgentsAlwaysAskPolicy object`

                      Tool calls require user confirmation before execution.

                    - `BetaManagedAgentsAutoPolicy object`

                      The server decides each tool call individually: it judges, from the tool, its input, and the session content so far, whether the call is safe to execute or high-risk, and evaluates it to allow when judged safe and to deny when judged high-risk. A call the server cannot reach a judgement on evaluates to ask, or for some causes to deny, for example when the organization is out of credits or has reached a spend limit.

              - `BetaManagedAgentsMCPToolset object`

                - `type: "mcp_toolset"`

                - `configs: array of BetaManagedAgentsMCPToolConfig`

                  - `enabled: boolean`

                  - `name: string`

                  - `permission_policy: BetaManagedAgentsAlwaysAllowPolicy or BetaManagedAgentsAlwaysAskPolicy or BetaManagedAgentsAutoPolicy`

                    Permission policy for tool execution.

                    - `BetaManagedAgentsAlwaysAllowPolicy object`

                      Tool calls are automatically approved without user confirmation.

                    - `BetaManagedAgentsAlwaysAskPolicy object`

                      Tool calls require user confirmation before execution.

                    - `BetaManagedAgentsAutoPolicy object`

                      The server decides each tool call individually: it judges, from the tool, its input, and the session content so far, whether the call is safe to execute or high-risk, and evaluates it to allow when judged safe and to deny when judged high-risk. A call the server cannot reach a judgement on evaluates to ask, or for some causes to deny, for example when the organization is out of credits or has reached a spend limit.

                - `default_config: BetaManagedAgentsMCPToolsetDefaultConfig`

                  Resolved default configuration for all tools from an MCP server.

                  - `enabled: boolean`

                  - `permission_policy: BetaManagedAgentsAlwaysAllowPolicy or BetaManagedAgentsAlwaysAskPolicy or BetaManagedAgentsAutoPolicy`

                    Permission policy for tool execution.

                    - `BetaManagedAgentsAlwaysAllowPolicy object`

                      Tool calls are automatically approved without user confirmation.

                    - `BetaManagedAgentsAlwaysAskPolicy object`

                      Tool calls require user confirmation before execution.

                    - `BetaManagedAgentsAutoPolicy object`

                      The server decides each tool call individually: it judges, from the tool, its input, and the session content so far, whether the call is safe to execute or high-risk, and evaluates it to allow when judged safe and to deny when judged high-risk. A call the server cannot reach a judgement on evaluates to ask, or for some causes to deny, for example when the organization is out of credits or has reached a spend limit.

                - `mcp_server_name: string`

              - `BetaManagedAgentsCustomTool object`

                A custom tool as returned in API responses.

                - `type: "custom"`

                - `description: string`

                - `input_schema: BetaManagedAgentsCustomToolInputSchema`

                  JSON Schema for custom tool input parameters.

                  - `type: "object"`

                  - `properties: optional map[unknown] or null`

                  - `required: optional array of string or null`

                - `name: string`

                - `permission_policy: optional BetaManagedAgentsAlwaysAllowPolicy or BetaManagedAgentsAlwaysAskPolicy or BetaManagedAgentsAutoPolicy`

                  Permission policy for this tool. Can be absent when none was set, which means always_allow.

                  - `BetaManagedAgentsAlwaysAllowPolicy object`

                    Tool calls are automatically approved without user confirmation.

                  - `BetaManagedAgentsAlwaysAskPolicy object`

                    Tool calls require user confirmation before execution.

                  - `BetaManagedAgentsAutoPolicy object`

                    The server decides each tool call individually: it judges, from the tool, its input, and the session content so far, whether the call is safe to execute or high-risk, and evaluates it to allow when judged safe and to deny when judged high-risk. A call the server cannot reach a judgement on evaluates to ask, or for some causes to deny, for example when the organization is out of credits or has reached a spend limit.

              - `BetaManagedAgentsMemoryToolset20261030 object`

                The memory toolset of an agent, with every default filled in.

                - `type: "memory_toolset_20261030"`

                - `configs: array of BetaManagedAgentsMemoryToolConfig`

                  The entries the request sent, in its order. Empty if it sent none.

                  - `type: BetaManagedAgentsMemoryToolName`

                    The same value as `name`.

                    - `"memory_list"`

                    - `"memory_read"`

                    - `"memory_search"`

                    - `"memory_write"`

                    - `"memory_str_replace"`

                    - `"memory_append"`

                    - `"memory_delete"`

                  - `enabled: boolean`

                  - `name: BetaManagedAgentsMemoryToolName`

                    Memory tool identifier. `memory_list`, `memory_read` and `memory_search` read. `memory_write`, `memory_str_replace`, `memory_append` and `memory_delete` write.

                  - `permission_policy: BetaManagedAgentsAlwaysAllowPolicy or BetaManagedAgentsAlwaysAskPolicy or BetaManagedAgentsAutoPolicy`

                    Permission policy for tool execution.

                    - `BetaManagedAgentsAlwaysAllowPolicy object`

                      Tool calls are automatically approved without user confirmation.

                    - `BetaManagedAgentsAlwaysAskPolicy object`

                      Tool calls require user confirmation before execution.

                    - `BetaManagedAgentsAutoPolicy object`

                      The server decides each tool call individually: it judges, from the tool, its input, and the session content so far, whether the call is safe to execute or high-risk, and evaluates it to allow when judged safe and to deny when judged high-risk. A call the server cannot reach a judgement on evaluates to ask, or for some causes to deny, for example when the organization is out of credits or has reached a spend limit.

                - `default_config: BetaManagedAgentsAgentToolsetDefaultConfig`

                  Resolved default configuration for agent tools.

            - `version: number`

              Version of the agent the snapshot was taken from.

              format: int32

    - `name: string`

      Human-readable name of the agent.

    - `skills: array of BetaManagedAgentsSandboxSkill`

      Folders of skills available to the agent, with `{session_id}` filled in.

      - `BetaManagedAgentsSandboxPathSkill object`

        A folder in the session's sandbox that contains skills, as returned in API responses.

      - `BetaManagedAgentsS3MountSkill object`

        An S3 folder that contains skills, as returned in API responses.

    - `system: string or null`

      System prompt. Null if unset.

    - `tools: array of BetaManagedAgentsBedrockAgentTool`

      Tool configurations available to the agent.

      - `BetaManagedAgentsAgentToolset20260401 object`

      - `BetaManagedAgentsMCPToolset object`

      - `BetaManagedAgentsCustomTool object`

        A custom tool as returned in API responses.

      - `BetaManagedAgentsMemoryToolset20261030 object`

        The memory toolset of an agent, with every default filled in.

    - `version: number`

      Version of the agent the session was created from.

      format: int32

  - `archived_at: string or null`

    When the session was archived. Null if not archived.

    format: date-time

  - `budget: BetaManagedAgentsBudgetLimit or null`

    The session's enforced spend ceiling, or null when no budget is set. The field can also be absent: read that as no budget.

    - `type: "limit"`

    - `max_list_cost: BetaMonetaryAmount`

      Maximum list cost the session may accrue. List price is used regardless of any negotiated discount, so the cap fires at or before the actual charge.

      - `amount: string`

        Amount in minor units of the currency, as an integer decimal string with no leading zeros: "2500" is $25.00 and "50" is fifty cents. A string rather than a number so no float rounding is ever applied.

        maxLength: 19, pattern: ^(0|[1-9]\d*)$

      - `currency: BetaCurrency`

        Uppercase ISO-4217 currency code. `USD` is the only currency currently supported; the accepted set is closed and grows only when a new currency is priced.

  - `created_at: string`

    When the session was created.

    format: date-time

  - `created_by: BetaManagedAgentsCallerIdentity or null`

    The caller that created the session. Null when no creator was recorded.

    - `BetaManagedAgentsPersonActor object`

      A person who signed in through an identity provider.

      - `type: "person_actor"`

      - `issuer: string`

        The person's identity provider.

        maxLength: 512

      - `subject: string`

        The person's subject at that identity provider.

        maxLength: 1024

    - `BetaManagedAgentsRoleActor object`

      An IAM role.

      - `type: "role_actor"`

      - `arn: string`

        The IAM role's ARN.

        maxLength: 768

      - `role_id: string`

        The IAM role's unique ID.

        maxLength: 128

    - `BetaManagedAgentsIAMUserActor object`

      An IAM user.

      - `type: "iam_user_actor"`

      - `arn: string`

        The IAM user's ARN at the time of the request. Renaming the user changes its ARN and not its ID.

        maxLength: 768

      - `iam_user_id: string`

        The IAM user's unique ID.

        maxLength: 128

    - `BetaManagedAgentsRootUserActor object`

      The root user of an AWS account.

      - `type: "root_user_actor"`

      - `arn: string`

        The root user's ARN.

        maxLength: 768

  - `environment_id: string`

    ARN of the sandbox where the session's built-in tools run.

  - `metadata: map[string]`

    Arbitrary key-value metadata.

  - `outcome_evaluations: array of BetaManagedAgentsOutcomeEvaluationResource`

    Per-outcome evaluation state. Amazon Bedrock does not support outcomes, so the list is empty unless the session already holds one.

    - `type: "outcome_evaluation"`

    - `completed_at: string or null`

      When the outcome reached a terminal result. Null while `pending`/`running`/`evaluating`.

      format: date-time

    - `description: string`

      What the agent should produce.

    - `explanation: string or null`

      Grader's verdict text from the most recent evaluation. For `satisfied`, explains why criteria are met; for `needs_revision` (intermediate), what's missing; for `failed`, why unrecoverable.

    - `iteration: number`

      0-indexed revision cycle the outcome is currently on.

      format: int32

    - `outcome_id: string`

      Server-generated outc_ ID for this outcome.

    - `result: string`

      Current evaluation state. `pending` before the agent begins work; `running` while producing or revising; `evaluating` while the grader scores; `satisfied`/`max_iterations_reached`/`failed`/`interrupted` are terminal.

  - `resource_arn: string or null`

    ARN of the session itself, not of an IAM role. It never changes. Null for a session that was created without one.

    maxLength: 512

  - `resources: array of BetaManagedAgentsBedrockSessionResource`

    Resources of the session's sandbox. They cannot be changed after the session is created.

    - `BetaManagedAgentsBedrockMemoryStoreResource object`

      A memory store attached to an agent session on Amazon Bedrock. `name` and `description` are copied from the memory store when the session is created.

      - `type: "memory_store"`

      - `id: string`

        Unique identifier of the resource.

        pattern: ^sesrsc_(local_)?01[1-9A-HJ-NP-Za-km-z]{22}$

      - `access: "read_write" or "read_only"`

        Access mode for the store. `read_write` if the request didn't set it.

        - `"read_write"`

        - `"read_only"`

      - `created_at: string`

        When the resource was created.

        format: date-time

      - `description: string`

        Description of the memory store when the session was created. Empty string when the store has none.

      - `instructions: string or null`

        Per-attachment guidance for the agent on how to use this store. Null if unset.

      - `memory_store_id: string`

        ID of the attached memory store (`memstore_...`).

      - `name: string`

        Display name of the memory store when the session was created.

      - `updated_at: string`

        When the resource was last updated.

        format: date-time

    - `BetaManagedAgentsS3MountResource object`

      An S3 folder mounted into the session's sandbox.

      - `type: "s3_mount"`

      - `id: string`

        Unique identifier of the resource.

        pattern: ^sesrsc_(local_)?01[1-9A-HJ-NP-Za-km-z]{22}$

      - `created_at: string`

        When the resource was created.

        format: date-time

      - `description: string or null`

        What the folder holds. Null if unset.

      - `instructions: string or null`

        How the agent should use the folder. Null if unset.

      - `is_output: boolean`

        Whether the agent writes finished work here.

      - `mount_as: "read_write" or "read_only"`

        The mode the folder is mounted in each time the sandbox starts, as set when the session was created. It does not report the folder's current mode.

        - `"read_write"`

        - `"read_only"`

      - `mount_path: string`

        Where the folder is mounted in the sandbox.

      - `region: string`

        AWS Region of the bucket.

      - `s3_uri: string`

        The S3 folder, with `{session_id}` filled in and exactly one trailing `/`.

      - `updated_at: string`

        When the resource was last updated.

        format: date-time

    - `BetaManagedAgentsS3ObjectResource object`

      One S3 object copied into the session's sandbox.

      - `type: "s3_object"`

      - `id: string`

        Unique identifier of the resource.

        pattern: ^sesrsc_(local_)?01[1-9A-HJ-NP-Za-km-z]{22}$

      - `created_at: string`

        When the resource was created.

        format: date-time

      - `description: string or null`

        What the file holds. Null if unset.

      - `instructions: string or null`

        How the agent should use the file. Null if unset.

      - `mount_path: string`

        Full path of the copied file in the sandbox.

      - `region: string`

        AWS Region of the bucket.

      - `s3_uri: string`

        The S3 object, with `{session_id}` filled in.

      - `updated_at: string`

        When the resource was last updated.

        format: date-time

    - `BetaManagedAgentsSandboxPathResource object`

      A folder or file that the session's sandbox already holds.

      - `type: "sandbox_path"`

      - `id: string`

        Unique identifier of the resource.

        pattern: ^sesrsc_(local_)?01[1-9A-HJ-NP-Za-km-z]{22}$

      - `created_at: string`

        When the resource was created.

        format: date-time

      - `description: string or null`

        What the path holds. Null if unset.

      - `instructions: string or null`

        How the agent should use the path. Null if unset.

      - `is_output: boolean`

        Whether the agent writes finished work here.

      - `path: string`

        Absolute path of the folder or file.

      - `updated_at: string`

        When the resource was last updated.

        format: date-time

  - `stats: BetaManagedAgentsSessionStats`

    Timing statistics for the session.

    - `active_seconds: optional number`

      Cumulative time in seconds the session spent in `running` status. Excludes idle time.

      format: double

    - `duration_seconds: optional number`

      Elapsed time since session creation in seconds. For terminated sessions, frozen at the final update.

      format: double

  - `status: "rescheduling" or "running" or "idle" or "terminated"`

    Current status of the session.

    - `"rescheduling"`

      Transient error occurred, retrying automatically.

    - `"running"`

      Agent is actively executing.

    - `"idle"`

      Agent is waiting for input, including user messages or tool confirmations. Sessions start in idle.

    - `"terminated"`

      Session has ended, either due to an error or completion.

  - `title: string or null`

    Human-readable session title. Null until set.

  - `updated_at: string`

    When the session was last updated.

    format: date-time

  - `usage: BetaManagedAgentsSessionUsage`

    Cumulative token usage for the session.

    - `active_seconds: optional number`

      Cumulative time in seconds during which the session had at least one thread in running status. Overlapping activity from concurrent threads is counted once, unlike `stats.active_seconds`, which sums each thread's own active time. This is the duration the session's runtime cost is priced on.

      format: double

    - `cache_creation: optional BetaManagedAgentsCacheCreationUsage`

      Tokens used to create prompt cache entries, broken down by cache TTL.

      - `ephemeral_1h_input_tokens: optional number`

        Tokens used to create 1-hour ephemeral cache entries.

        format: int64

      - `ephemeral_5m_input_tokens: optional number`

        Tokens used to create 5-minute ephemeral cache entries.

        format: int64

    - `cache_read_input_tokens: optional number`

      Total tokens read from prompt cache.

      format: int64

    - `input_tokens: optional number`

      Total input tokens consumed across all turns.

      format: int64

    - `list_cost: optional BetaMonetaryAmount or null`

      Cumulative list cost of the session across all turns, priced at public list rates. Absent until cost tracking is available for the session.

    - `output_tokens: optional number`

      Total output tokens generated across all turns.

      format: int64

    - `server_tool_use: optional BetaManagedAgentsServerToolUsage or null`

      Cumulative server-executed tool usage across all turns. Absent until server-tool tracking is available for the session.

      - `web_fetch_requests: optional number`

        Number of server-executed web fetch requests.

        format: int32

      - `web_search_requests: optional number`

        Number of server-executed web search requests.

        format: int32

  - `working_directory: string`

    Absolute path in the sandbox where the session's built-in tools start.

  - `execution_identity: optional BetaManagedAgentsBedrockExecutionIdentity or null`

    The IAM role that the session runs as, as an object: `{"type": "aws_role", "role_arn": "<role ARN>"}`. The role is set when the session is created and does not change. It is not the execution role of the sandbox that `environment_id` names. This field is null only for a session that was stored with no role, which no request can create.

    - `BetaManagedAgentsAWSRoleExecutionIdentity object`

      An AWS IAM role principal as returned in API responses.

      - `type: "aws_role"`

      - `role_arn: string`

        The IAM role's ARN.

## Example

```bash
curl https://bedrock.$AWS_REGION.amazonaws.com/anthropic/v1/sessions \
    -H 'Content-Type: application/json' \
    -H 'anthropic-version: 2026-10-21' \
    -H 'anthropic-beta: managed-agents-2026-04-01' \
    --aws-sigv4 "aws:amz:$AWS_REGION:bedrock" \
    --user "$AWS_ACCESS_KEY_ID:$AWS_SECRET_ACCESS_KEY" \
    -H "x-amz-security-token: $AWS_SESSION_TOKEN" \
    -d '{
          "agent": "agent_011CZkYpogX7uDKUyvBTophP",
          "environment_id": "arn:aws:bedrock-agentcore:us-east-1:111122223333:runtime/example-sandbox-a1b2c3d4e5",
          "execution_identity": {
            "role_arn": "arn:aws:iam::111122223333:role/ExampleRole",
            "type": "aws_role"
          },
          "initial_events": [
            {
              "content": [
                {
                  "text": "Summarize claim 2291.",
                  "type": "text"
                }
              ],
              "type": "user.message"
            }
          ],
          "resources": [
            {
              "mount_as": "read_write",
              "mount_path": "/mnt/outputs",
              "region": "us-east-1",
              "s3_uri": "s3://acme-agents/outputs/{session_id}/",
              "type": "s3_mount",
              "description": "The finished claim report",
              "is_output": true
            }
          ],
          "title": "Claim 2291"
        }'
```

### Response (200)

```json
{
  "id": "sesn_011CZkZAtmR3yMPDzynEDxu7",
  "agent": {
    "id": "agent_011CZkYpogX7uDKUyvBTophP",
    "description": "A general-purpose starter agent.",
    "mcp_servers": [],
    "model": {
      "id": "us.anthropic.claude-sonnet-5-5",
      "effort": {
        "type": "low"
      },
      "inference_geo": "inference_geo",
      "speed": "standard"
    },
    "multiagent": null,
    "name": "My First Agent",
    "skills": [
      {
        "path": "/opt/company-skills",
        "type": "sandbox_path"
      }
    ],
    "system": "You are a general-purpose agent that can research, write code, run commands, and use connected tools to complete the user's task end to end.",
    "tools": [
      {
        "configs": [],
        "default_config": {
          "enabled": true,
          "permission_policy": {
            "type": "always_ask"
          }
        },
        "type": "agent_toolset_20260401"
      }
    ],
    "type": "agent",
    "version": 1
  },
  "archived_at": null,
  "budget": null,
  "created_at": "2026-03-15T10:00:00Z",
  "created_by": {
    "arn": "arn:aws:iam::111122223333:role/ExampleRole",
    "role_id": "AROAEXAMPLEID",
    "type": "role_actor"
  },
  "environment_id": "arn:aws:bedrock-agentcore:us-east-1:111122223333:runtime/example-sandbox-a1b2c3d4e5",
  "metadata": {
    "foo": "bar"
  },
  "outcome_evaluations": [],
  "resource_arn": null,
  "resources": [
    {
      "id": "sesrsc_011CZkZB2nPq8yVxKdE4wQ1b",
      "created_at": "2026-03-15T10:00:00Z",
      "description": "The finished claim report",
      "instructions": null,
      "is_output": true,
      "mount_as": "read_write",
      "mount_path": "/mnt/outputs",
      "region": "us-east-1",
      "s3_uri": "s3://acme-agents/outputs/sesn_011CZkZAtmR3yMPDzynEDxu7/",
      "type": "s3_mount",
      "updated_at": "2026-03-15T10:00:00Z"
    }
  ],
  "stats": {
    "active_seconds": 0,
    "duration_seconds": 0
  },
  "status": "idle",
  "title": "Claim 2291",
  "type": "session",
  "updated_at": "2026-03-15T10:00:00Z",
  "usage": {
    "active_seconds": 0,
    "cache_creation": {
      "ephemeral_1h_input_tokens": 0,
      "ephemeral_5m_input_tokens": 0
    },
    "cache_read_input_tokens": 0,
    "input_tokens": 0,
    "list_cost": {
      "amount": "2500",
      "currency": "USD"
    },
    "output_tokens": 0,
    "server_tool_use": {
      "web_fetch_requests": 0,
      "web_search_requests": 3
    }
  },
  "working_directory": "/mnt/workspace",
  "execution_identity": {
    "role_arn": "arn:aws:iam::111122223333:role/ExampleRole",
    "type": "aws_role"
  }
}
```