---
title: Create Session
url: https://platform.claude.com/docs/en/api/beta/sessions/create
---

# Create Session

See the [Amazon Bedrock version](/docs/en/api/http/beta/bedrock/sessions/create.md) of this page.

**POST** `/v1/sessions`

Create Session

## Headers

- `"anthropic-version": optional string`

  The version of the Claude API you want to use.

  Read more about versioning and our version history [here](https://platform.claude.com/docs/en/api/versioning?sdk=http).

- `"anthropic-beta": optional array of AnthropicBeta`

  This endpoint is in beta: requests must send `managed-agents-2026-04-01` in this header.

  - `string`

  - `"computer-use-2024-10-22"`

  - `"computer-use-2025-01-24"`

  - `"output-128k-2025-02-19"`

  - `"mcp-client-2025-04-04"`

  - `"mcp-client-2025-11-20"`

  - `"dev-full-thinking-2025-05-14"`

  - `"interleaved-thinking-2025-05-14"`

  - `"code-execution-2025-05-22"`

  - `"context-1m-2025-08-07"`

  - `"context-management-2025-06-27"`

  - `"model-context-window-exceeded-2025-08-26"`

  - `"fast-mode-2026-02-01"`

  - `"output-300k-2026-03-24"`

  - `"user-profiles-2026-03-24"`

  - `"user-profiles-2026-08-18"`

  - `"user-profiles-2026-09-04"`

  - `"advisor-tool-2026-03-01"`

  - `"managed-agents-2026-04-01"`

  - `"dreaming-2026-04-21"`

  - `"thinking-token-count-2026-05-13"`

  - `"server-side-fallback-2026-06-01"`

  - `"server-side-fallback-2026-07-01"`

  - `"fallback-credit-2026-06-01"`

  - `"fallback-credit-2026-07-01"`

  - `"agent-memory-2026-07-22"`

  - `"mid-conversation-tool-changes-2026-07-01"`

  - `"compact-2026-01-12"`

  - `"computer-use-2025-11-24"`

  - `"mcp-tunnels-2026-06-22"`

  - `"structured-outputs-2025-11-13"`

  - `"task-budgets-2026-03-13"`

  - `"thinking-display-updates-2026-08-18"`

  - `"mid-conversation-output-config-2026-07-01"`

  - `"thinking-binding-controls-2026-08-01"`

  - `"mid-conversation-system-clear-at-2026-08-21"`

  - `"compact-2026-09-04"`

  - `"inline-tools-2026-09-15"`

  - `"mcp-client-2026-09-15"`

  - `"ce-plugins-2026-09-01"`

  - `"spend-limit-reads-2026-09-26"`

  - `"telemetry-destinations-2026-08-11"`

  - `"webhooks-2026-10-07"`

  - `"admin-user-sign-out-2026-10-08"`

  - `"message-threads-2026-08-12"`

  - `"analytics-usage-cost-2026-08-24"`

  - `"experimental-claude-tag-2026-10-21"`

  - `"admin-ip-allowlist-2026-10-22"`

  - `"ce-claude-code-managed-settings-2026-10-06"`

  - `"ce-connectors-2026-09-16"`

  - `"ce-project-tags-2026-10-09"`

  - `"efs-2026-10-01"`

  - `"google-managed-data-controls-2026-09-01"`

  - `"mcp-client-2026-11-21"`

  - `"platform-efs-attestation-2026-11-05"`

  - `"resumption-2026-10-08"`

  - `"thinking-display-titles-2026-12-01"`

  - `"user-profiles-billing-2026-10-01"`

- `"anthropic-workspace-id": optional string`

  Optional header to select the Workspace for this request. The value is a Workspace ID (for example, `wrkspc_011CZkZaBF1tNoB5wlCeusgy`).

  Only needed for credentials that can act on more than one Workspace. A credential that belongs to a specific Workspace may omit it; if sent, it must match that Workspace.

## Body parameters

- `agent: string or BetaManagedAgentsAgentParams or BetaManagedAgentsAgentWithOverridesParams`

  Agent identifier. Accepts the `agent` ID string, which pins the latest version for the session, or an `agent` object with both id and version specified.

  - `string`

  - `BetaManagedAgentsAgentParams object`

    Specification for an Agent. Provide a specific `version` or use the short-form `agent="agent_id"` for the most recent version

    - `type: "agent"`

    - `id: string`

      The `agent` ID.

      minLength: 1, maxLength: 128

    - `version: optional number`

      The specific `agent` version to use. Omit to use the latest version. Must be at least 1 if specified.

      format: int32

  - `BetaManagedAgentsAgentWithOverridesParams object`

    Reference to an `agent` plus optional configuration overrides. Each provided field replaces the agent's value for the caller's use; the agent resource is unchanged.

    - `type: "agent_with_overrides"`

    - `id: string`

      The `agent` ID.

      minLength: 1, maxLength: 128

    - `mcp_servers: optional array of BetaManagedAgentsURLMCPServerParams`

      Replacement MCP server list. Full replacement: the provided array becomes the MCP servers. Send an empty array to clear; omit to preserve the agent's servers.

      - `type: "url"`

      - `name: string`

        Unique name for this server, referenced by mcp_toolset configurations. 1-255 characters.

        minLength: 1, maxLength: 255

      - `url: string`

        Endpoint URL for the MCP server.

        maxLength: 2048

    - `model: optional BetaManagedAgentsModel or BetaManagedAgentsModelConfigParams`

      Replacement model. Accepts the model string, e.g. `claude-opus-5-5`, or a `model_config` object. Omit to use the agent's model.

      - `BetaManagedAgentsModel = "claude-opus-5-6" or "claude-sonnet-5-6" or "claude-fable-5-2" or 15 more or string`

        The model that will power your agent.

        See [models](https://docs.anthropic.com/en/docs/models-overview) for additional details and options.

        - `"claude-opus-5-6"`

          Powerful intelligence for coding, knowledge work, and long-running agents

        - `"claude-sonnet-5-6"`

          Efficient model for coding and agents

        - `"claude-fable-5-2"`

          Built for the most ambitious work in coding, enterprise workflows, and the sciences

        - `"claude-haiku-5-5"`

          Fastest model for high-volume, real-time tasks

        - `"claude-sonnet-5-5"`

          Efficient model for coding and agents

        - `"claude-opus-5-5"`

          Powerful intelligence for coding, knowledge work, and long-running agents

        - `"claude-fable-5-1"`

          Frontier intelligence for ambitious tasks across coding, scientific discovery, and enterprise workflows

        - `"claude-sonnet-5"`

          Efficient model for coding and agents

        - `"claude-fable-5"`

          Next generation of intelligence for the hardest knowledge work and coding problems

        - `"claude-opus-5"`

          Powerful intelligence for long-running agents and coding

        - `"claude-opus-4-8"`

          Powerful intelligence for long-running agents and coding

        - `"claude-opus-4-7"`

          Powerful intelligence for long-running agents and coding

        - `"claude-opus-4-6"`

          Powerful intelligence for long-running agents and coding

        - `"claude-sonnet-4-6"`

          Best combination of speed and intelligence

        - `"claude-haiku-4-5"`

        - `"claude-haiku-4-5-20251001"`

        - `"claude-opus-4-5"`

          **Deprecated**: Will reach end-of-life on January 22, 2027. Please migrate to claude-opus-5-5. Visit https://docs.anthropic.com/en/docs/resources/model-deprecations for more information.

          Powerful intelligence for long-running agents and coding

        - `"claude-opus-4-5-20251101"`

          **Deprecated**: Will reach end-of-life on January 22, 2027. Please migrate to claude-opus-5-5. Visit https://docs.anthropic.com/en/docs/resources/model-deprecations for more information.

          Powerful intelligence for long-running agents and coding

        - `string`

      - `BetaManagedAgentsModelConfigParams object`

        An object that defines additional configuration control over model use

        - `id: BetaManagedAgentsModel`

          The model that will power your agent.

          See [models](https://docs.anthropic.com/en/docs/models-overview) for additional details and options.

        - `effort: optional "low" or "medium" or "high" or 2 more or BetaManagedAgentsEffortLow or BetaManagedAgentsEffortMedium or 3 more or null`

          How hard Claude works on each inference call. Accepts a bare level string (`"high"`) or `{"type": "high"}`. On create, omitting it resolves the per-model default; on update, omitting it leaves the stored value unchanged.

          - `"low"`

            Low effort. Favors latency over reasoning depth.

          - `"medium"`

            Medium effort. Balances latency and reasoning depth.

          - `"high"`

            High effort. Favors reasoning depth.

          - `"xhigh"`

            Extra-high effort. Not all models accept this level.

          - `"max"`

            Maximum effort. Favors reasoning depth over latency.

          - `BetaManagedAgentsEffortLow object`

            Low effort. Favors latency over reasoning depth.

            - `type: "low"`

          - `BetaManagedAgentsEffortMedium object`

            Medium effort. Balances latency and reasoning depth.

            - `type: "medium"`

          - `BetaManagedAgentsEffortHigh object`

            High effort. Favors reasoning depth.

            - `type: "high"`

          - `BetaManagedAgentsEffortXHigh object`

            Extra-high effort. Not all models accept this level.

            - `type: "xhigh"`

          - `BetaManagedAgentsEffortMax object`

            Maximum effort. Favors reasoning depth over latency.

            - `type: "max"`

        - `inference_geo: optional string or null`

          Geographic region for model inference. When unset, requests fall through to the workspace's default_inference_geo. On update, `model` is whole-object replacement — omitting inference_geo clears it.

        - `speed: optional "standard" or "fast" or null`

          Inference speed mode. `fast` provides significantly faster output token generation at premium pricing. Defaults to `standard`. Not all models support `fast`; invalid combinations are rejected at create time.

          - `"standard"`

          - `"fast"`

    - `skills: optional array of BetaManagedAgentsSkillParams`

      Replacement skill list. Full replacement: the provided array becomes the skills. Send an empty array to clear; omit to preserve the agent's skills.

      - `BetaManagedAgentsAnthropicSkillParams object`

        An Anthropic-managed skill.

        - `type: "anthropic"`

        - `skill_id: string`

          Identifier of the Anthropic skill (e.g., "xlsx").

          minLength: 1, maxLength: 64

        - `version: optional string or null`

          Version to pin. Defaults to latest if omitted.

          minLength: 1, maxLength: 64

      - `BetaManagedAgentsCustomSkillParams object`

        A user-created custom skill.

        - `type: "custom"`

        - `skill_id: string`

          Tagged ID of the custom skill (e.g., "skill_01XJ5...").

          minLength: 1, maxLength: 64

        - `version: optional string or null`

          Version to pin. Defaults to latest if omitted.

          minLength: 1, maxLength: 64

    - `system: optional string or null`

      Replacement system prompt. Up to 400,000 bytes of UTF-8 text. Set to null to clear the agent's system prompt; omit to preserve it.

    - `tools: optional array of BetaManagedAgentsAgentToolset20260401Params or BetaManagedAgentsMCPToolsetParams or BetaManagedAgentsCustomToolParams`

      Replacement tool list. Full replacement: the provided array becomes the tool configuration. Send an empty array to clear; omit to preserve the agent's tools.

      - `BetaManagedAgentsAgentToolset20260401Params object`

        Configuration for built-in agent tools. Use this to enable or disable groups of tools available to the agent.

        - `type: "agent_toolset_20260401"`

        - `configs: optional array of BetaManagedAgentsAgentToolConfigParams`

          Per-tool configuration overrides.

          - `BetaManagedAgentsBashToolConfigParams object`

            Configuration override for the bash tool.

            - `type: optional "bash"`

            - `name: "bash"`

              Must be "bash".

            - `enabled: optional boolean or null`

              Whether this tool is enabled and available to Claude. Overrides the default_config setting.

            - `permission_policy: optional BetaManagedAgentsAlwaysAllowPolicy or BetaManagedAgentsAlwaysAskPolicy or BetaManagedAgentsAutoPolicy or null`

              Permission policy for this tool. Controls whether tool calls are auto-approved or require confirmation.

              - `BetaManagedAgentsAlwaysAllowPolicy object`

                Tool calls are automatically approved without user confirmation.

                - `type: "always_allow"`

              - `BetaManagedAgentsAlwaysAskPolicy object`

                Tool calls require user confirmation before execution.

                - `type: "always_ask"`

              - `BetaManagedAgentsAutoPolicy object`

                The server decides each tool call individually: it judges, from the tool, its input, and the session content so far, whether the call is safe to execute or high-risk, and evaluates it to allow when judged safe and to deny when judged high-risk. A call the server cannot reach a judgement on evaluates to ask, or for some causes to deny, for example when the organization is out of credits or has reached a spend limit.

                - `type: "auto"`

          - `BetaManagedAgentsEditToolConfigParams object`

            Configuration override for the edit tool.

            - `type: optional "edit"`

            - `name: "edit"`

              Must be "edit".

            - `enabled: optional boolean or null`

              Whether this tool is enabled and available to Claude. Overrides the default_config setting.

            - `permission_policy: optional BetaManagedAgentsAlwaysAllowPolicy or BetaManagedAgentsAlwaysAskPolicy or BetaManagedAgentsAutoPolicy or null`

              Permission policy for this tool. Controls whether tool calls are auto-approved or require confirmation.

              - `BetaManagedAgentsAlwaysAllowPolicy object`

                Tool calls are automatically approved without user confirmation.

              - `BetaManagedAgentsAlwaysAskPolicy object`

                Tool calls require user confirmation before execution.

              - `BetaManagedAgentsAutoPolicy object`

                The server decides each tool call individually: it judges, from the tool, its input, and the session content so far, whether the call is safe to execute or high-risk, and evaluates it to allow when judged safe and to deny when judged high-risk. A call the server cannot reach a judgement on evaluates to ask, or for some causes to deny, for example when the organization is out of credits or has reached a spend limit.

          - `BetaManagedAgentsReadToolConfigParams object`

            Configuration override for the read tool.

            - `type: optional "read"`

            - `name: "read"`

              Must be "read".

            - `enabled: optional boolean or null`

              Whether this tool is enabled and available to Claude. Overrides the default_config setting.

            - `permission_policy: optional BetaManagedAgentsAlwaysAllowPolicy or BetaManagedAgentsAlwaysAskPolicy or BetaManagedAgentsAutoPolicy or null`

              Permission policy for this tool. Controls whether tool calls are auto-approved or require confirmation.

              - `BetaManagedAgentsAlwaysAllowPolicy object`

                Tool calls are automatically approved without user confirmation.

              - `BetaManagedAgentsAlwaysAskPolicy object`

                Tool calls require user confirmation before execution.

              - `BetaManagedAgentsAutoPolicy object`

                The server decides each tool call individually: it judges, from the tool, its input, and the session content so far, whether the call is safe to execute or high-risk, and evaluates it to allow when judged safe and to deny when judged high-risk. A call the server cannot reach a judgement on evaluates to ask, or for some causes to deny, for example when the organization is out of credits or has reached a spend limit.

          - `BetaManagedAgentsWriteToolConfigParams object`

            Configuration override for the write tool.

            - `type: optional "write"`

            - `name: "write"`

              Must be "write".

            - `enabled: optional boolean or null`

              Whether this tool is enabled and available to Claude. Overrides the default_config setting.

            - `permission_policy: optional BetaManagedAgentsAlwaysAllowPolicy or BetaManagedAgentsAlwaysAskPolicy or BetaManagedAgentsAutoPolicy or null`

              Permission policy for this tool. Controls whether tool calls are auto-approved or require confirmation.

              - `BetaManagedAgentsAlwaysAllowPolicy object`

                Tool calls are automatically approved without user confirmation.

              - `BetaManagedAgentsAlwaysAskPolicy object`

                Tool calls require user confirmation before execution.

              - `BetaManagedAgentsAutoPolicy object`

                The server decides each tool call individually: it judges, from the tool, its input, and the session content so far, whether the call is safe to execute or high-risk, and evaluates it to allow when judged safe and to deny when judged high-risk. A call the server cannot reach a judgement on evaluates to ask, or for some causes to deny, for example when the organization is out of credits or has reached a spend limit.

          - `BetaManagedAgentsGlobToolConfigParams object`

            Configuration override for the glob tool.

            - `type: optional "glob"`

            - `name: "glob"`

              Must be "glob".

            - `enabled: optional boolean or null`

              Whether this tool is enabled and available to Claude. Overrides the default_config setting.

            - `permission_policy: optional BetaManagedAgentsAlwaysAllowPolicy or BetaManagedAgentsAlwaysAskPolicy or BetaManagedAgentsAutoPolicy or null`

              Permission policy for this tool. Controls whether tool calls are auto-approved or require confirmation.

              - `BetaManagedAgentsAlwaysAllowPolicy object`

                Tool calls are automatically approved without user confirmation.

              - `BetaManagedAgentsAlwaysAskPolicy object`

                Tool calls require user confirmation before execution.

              - `BetaManagedAgentsAutoPolicy object`

                The server decides each tool call individually: it judges, from the tool, its input, and the session content so far, whether the call is safe to execute or high-risk, and evaluates it to allow when judged safe and to deny when judged high-risk. A call the server cannot reach a judgement on evaluates to ask, or for some causes to deny, for example when the organization is out of credits or has reached a spend limit.

          - `BetaManagedAgentsGrepToolConfigParams object`

            Configuration override for the grep tool.

            - `type: optional "grep"`

            - `name: "grep"`

              Must be "grep".

            - `enabled: optional boolean or null`

              Whether this tool is enabled and available to Claude. Overrides the default_config setting.

            - `permission_policy: optional BetaManagedAgentsAlwaysAllowPolicy or BetaManagedAgentsAlwaysAskPolicy or BetaManagedAgentsAutoPolicy or null`

              Permission policy for this tool. Controls whether tool calls are auto-approved or require confirmation.

              - `BetaManagedAgentsAlwaysAllowPolicy object`

                Tool calls are automatically approved without user confirmation.

              - `BetaManagedAgentsAlwaysAskPolicy object`

                Tool calls require user confirmation before execution.

              - `BetaManagedAgentsAutoPolicy object`

                The server decides each tool call individually: it judges, from the tool, its input, and the session content so far, whether the call is safe to execute or high-risk, and evaluates it to allow when judged safe and to deny when judged high-risk. A call the server cannot reach a judgement on evaluates to ask, or for some causes to deny, for example when the organization is out of credits or has reached a spend limit.

          - `BetaManagedAgentsWebFetchToolConfigParams object`

            Configuration override for the web_fetch tool.

            - `type: optional "web_fetch"`

            - `name: "web_fetch"`

              Must be "web_fetch".

            - `allowed_domains: optional array of string`

              Only fetch URLs whose host is one of these domains or a subdomain of one. Each entry is a plain hostname like "docs.example.com" (no scheme, port, or path). At most 64 entries; an empty list is rejected (omit the field instead). Cannot be combined with blocked_domains.

            - `blocked_domains: optional array of string`

              Never fetch URLs whose host is one of these domains or a subdomain of one. Each entry is a plain hostname like "ads.example.com" (no scheme, port, or path). At most 64 entries; an empty list is rejected (omit the field instead). Cannot be combined with allowed_domains.

            - `enabled: optional boolean or null`

              Whether this tool is enabled and available to Claude. Overrides the default_config setting.

            - `max_content_tokens: optional number or null`

              Maximum number of tokens of fetched text content to include in context per call. Does not apply to binary content such as PDFs.

              format: int32

            - `permission_policy: optional BetaManagedAgentsAlwaysAllowPolicy or BetaManagedAgentsAlwaysAskPolicy or BetaManagedAgentsAutoPolicy or null`

              Permission policy for this tool. Controls whether tool calls are auto-approved or require confirmation.

              - `BetaManagedAgentsAlwaysAllowPolicy object`

                Tool calls are automatically approved without user confirmation.

              - `BetaManagedAgentsAlwaysAskPolicy object`

                Tool calls require user confirmation before execution.

              - `BetaManagedAgentsAutoPolicy object`

                The server decides each tool call individually: it judges, from the tool, its input, and the session content so far, whether the call is safe to execute or high-risk, and evaluates it to allow when judged safe and to deny when judged high-risk. A call the server cannot reach a judgement on evaluates to ask, or for some causes to deny, for example when the organization is out of credits or has reached a spend limit.

            - `url_sources: optional BetaManagedAgentsWebFetchURLSourcesParams or null`

              Which sources contribute URLs the tool may fetch. Omit to allow every source.

              - `client_tool_results: optional BetaManagedAgentsWebFetchURLSourceToolFilterParams or null`

                Which custom tools' results contribute URLs that may be fetched: "all" (the default), "none", or an only or except list. Each name in a list must be a custom tool in the same tools array.

                - `BetaManagedAgentsWebFetchURLSourceShorthand = "all" or "none"`

                  String form of a url_sources value that has no field other than its type: "all" means {"type": "all"} and "none" means {"type": "none"}.

                  - `"all"`

                  - `"none"`

                - `BetaManagedAgentsWebFetchURLSourceToolFilter = BetaManagedAgentsWebFetchURLSourceAll or BetaManagedAgentsWebFetchURLSourceNone or BetaManagedAgentsWebFetchURLSourceOnly or BetaManagedAgentsWebFetchURLSourceExcept`

                  Which tools' results contribute URLs that may be fetched.

                  - `BetaManagedAgentsWebFetchURLSourceAll object`

                    Every URL from this source may be fetched. This is the default.

                    - `type: "all"`

                  - `BetaManagedAgentsWebFetchURLSourceNone object`

                    This source contributes no URLs that may be fetched.

                    - `type: "none"`

                  - `BetaManagedAgentsWebFetchURLSourceOnly object`

                    Only the named tools' results contribute URLs that may be fetched.

                    - `type: "only"`

                    - `tools: array of BetaManagedAgentsWebFetchURLSourceToolReference`

                      The tools whose results contribute. Between 1 and 128 entries, each with a different name. An empty list is rejected; use "none" to allow no tool's results.

                      - `type: "tool_reference"`

                        Must be "tool_reference".

                      - `name: string`

                        Name of the tool. Compared exactly, so upper and lower case letters are different.

                        minLength: 1, maxLength: 128

                  - `BetaManagedAgentsWebFetchURLSourceExcept object`

                    Every tool's results contribute URLs that may be fetched, except the named tools' results.

                    - `type: "except"`

                    - `tools: array of BetaManagedAgentsWebFetchURLSourceToolReference`

                      The tools whose results do not contribute. Between 1 and 128 entries, each with a different name. An empty list is rejected; use "all" to leave out no tool's results.

                      - `type: "tool_reference"`

                        Must be "tool_reference".

                      - `name: string`

                        Name of the tool. Compared exactly, so upper and lower case letters are different.

                        minLength: 1, maxLength: 128

              - `server_tool_results: optional BetaManagedAgentsWebFetchURLSourceToolFilterParams or null`

                Which of the web_search and web_fetch tools' results contribute URLs that may be fetched: "all" (the default), "none", or an only or except list. Each name in a list must be "web_search" or "web_fetch".

              - `user_input: optional BetaManagedAgentsWebFetchURLSourceUserInputParams or null`

                Whether URLs in the text of user messages may be fetched: "all" (the default) or "none".

                - `BetaManagedAgentsWebFetchURLSourceShorthand = "all" or "none"`

                  String form of a url_sources value that has no field other than its type: "all" means {"type": "all"} and "none" means {"type": "none"}.

                - `BetaManagedAgentsWebFetchURLSourceUserInput = BetaManagedAgentsWebFetchURLSourceAll or BetaManagedAgentsWebFetchURLSourceNone`

                  Whether URLs in the text of user messages may be fetched.

                  - `BetaManagedAgentsWebFetchURLSourceAll object`

                    Every URL from this source may be fetched. This is the default.

                  - `BetaManagedAgentsWebFetchURLSourceNone object`

                    This source contributes no URLs that may be fetched.

          - `BetaManagedAgentsWebSearchToolConfigParams object`

            Configuration override for the web_search tool.

            - `type: optional "web_search"`

            - `name: "web_search"`

              Must be "web_search".

            - `allowed_domains: optional array of string`

              Only return search results whose host is one of these domains or a subdomain of one. Each entry is a plain hostname like "docs.example.com" (no scheme or port; an optional path suffix is accepted). At most 64 entries; an empty list is rejected (omit the field instead). Cannot be combined with blocked_domains.

            - `blocked_domains: optional array of string`

              Never return search results whose host is one of these domains or a subdomain of one. Each entry is a plain hostname like "ads.example.com" (no scheme or port; an optional path suffix is accepted). At most 64 entries; an empty list is rejected (omit the field instead). Cannot be combined with allowed_domains.

            - `enabled: optional boolean or null`

              Whether this tool is enabled and available to Claude. Overrides the default_config setting.

            - `permission_policy: optional BetaManagedAgentsAlwaysAllowPolicy or BetaManagedAgentsAlwaysAskPolicy or BetaManagedAgentsAutoPolicy or null`

              Permission policy for this tool. Controls whether tool calls are auto-approved or require confirmation.

              - `BetaManagedAgentsAlwaysAllowPolicy object`

                Tool calls are automatically approved without user confirmation.

              - `BetaManagedAgentsAlwaysAskPolicy object`

                Tool calls require user confirmation before execution.

              - `BetaManagedAgentsAutoPolicy object`

                The server decides each tool call individually: it judges, from the tool, its input, and the session content so far, whether the call is safe to execute or high-risk, and evaluates it to allow when judged safe and to deny when judged high-risk. A call the server cannot reach a judgement on evaluates to ask, or for some causes to deny, for example when the organization is out of credits or has reached a spend limit.

            - `user_location: optional BetaManagedAgentsUserLocation or null`

              Approximate user location for search result localization.

              - `type: "approximate"`

                Location precision. Only "approximate" is supported.

              - `city: optional string or null`

                City name.

                minLength: 1, maxLength: 255

              - `country: optional string or null`

                Two-letter ISO 3166-1 country code, uppercase.

                pattern: ^[A-Z]{2}$

              - `region: optional string or null`

                Region or state name.

                minLength: 1, maxLength: 255

              - `timezone: optional string or null`

                IANA timezone identifier, e.g. "America/Los_Angeles".

                minLength: 1, maxLength: 255

        - `default_config: optional BetaManagedAgentsAgentToolsetDefaultConfigParams or null`

          Default configuration applied to all tools in this set.

          - `enabled: optional boolean or null`

            Whether tools are enabled and available to Claude by default. Defaults to true if not specified.

          - `permission_policy: optional BetaManagedAgentsAlwaysAllowPolicy or BetaManagedAgentsAlwaysAskPolicy or BetaManagedAgentsAutoPolicy or null`

            Default permission policy for tools. Controls whether tool calls are auto-approved or require confirmation.

            - `BetaManagedAgentsAlwaysAllowPolicy object`

              Tool calls are automatically approved without user confirmation.

            - `BetaManagedAgentsAlwaysAskPolicy object`

              Tool calls require user confirmation before execution.

            - `BetaManagedAgentsAutoPolicy object`

              The server decides each tool call individually: it judges, from the tool, its input, and the session content so far, whether the call is safe to execute or high-risk, and evaluates it to allow when judged safe and to deny when judged high-risk. A call the server cannot reach a judgement on evaluates to ask, or for some causes to deny, for example when the organization is out of credits or has reached a spend limit.

      - `BetaManagedAgentsMCPToolsetParams object`

        Configuration for tools from an MCP server defined in `mcp_servers`.

        - `type: "mcp_toolset"`

        - `mcp_server_name: string`

          Name of the MCP server. Must match a server name from the mcp_servers array. 1-255 characters.

          minLength: 1, maxLength: 255

        - `configs: optional array of BetaManagedAgentsMCPToolConfigParams`

          Per-tool configuration overrides.

          - `name: string`

            Name of the MCP tool to configure. 1-128 characters.

            minLength: 1, maxLength: 128

          - `enabled: optional boolean or null`

            Whether this tool is enabled. Overrides the `default_config` setting.

          - `permission_policy: optional BetaManagedAgentsAlwaysAllowPolicy or BetaManagedAgentsAlwaysAskPolicy or BetaManagedAgentsAutoPolicy or null`

            Permission policy for this tool. Overrides the `default_config` setting.

            - `BetaManagedAgentsAlwaysAllowPolicy object`

              Tool calls are automatically approved without user confirmation.

            - `BetaManagedAgentsAlwaysAskPolicy object`

              Tool calls require user confirmation before execution.

            - `BetaManagedAgentsAutoPolicy object`

              The server decides each tool call individually: it judges, from the tool, its input, and the session content so far, whether the call is safe to execute or high-risk, and evaluates it to allow when judged safe and to deny when judged high-risk. A call the server cannot reach a judgement on evaluates to ask, or for some causes to deny, for example when the organization is out of credits or has reached a spend limit.

        - `default_config: optional BetaManagedAgentsMCPToolsetDefaultConfigParams or null`

          Default configuration for all tools from this server.

          - `enabled: optional boolean or null`

            Whether tools are enabled by default. Defaults to true if not specified.

          - `permission_policy: optional BetaManagedAgentsAlwaysAllowPolicy or BetaManagedAgentsAlwaysAskPolicy or BetaManagedAgentsAutoPolicy or null`

            Default permission policy for tools from this server.

            - `BetaManagedAgentsAlwaysAllowPolicy object`

              Tool calls are automatically approved without user confirmation.

            - `BetaManagedAgentsAlwaysAskPolicy object`

              Tool calls require user confirmation before execution.

            - `BetaManagedAgentsAutoPolicy object`

              The server decides each tool call individually: it judges, from the tool, its input, and the session content so far, whether the call is safe to execute or high-risk, and evaluates it to allow when judged safe and to deny when judged high-risk. A call the server cannot reach a judgement on evaluates to ask, or for some causes to deny, for example when the organization is out of credits or has reached a spend limit.

      - `BetaManagedAgentsCustomToolParams object`

        A custom tool that the API client runs rather than the agent. Calls reach the client as `agent.custom_tool_use` events, and each event says what the client does next. The tool's `permission_policy` sets how the server decides each call: it allows the call (`always_allow`), asks for a `user.tool_confirmation` first (`always_ask`), or judges each call and can allow it, ask or refuse it (`auto`).

        - `type: "custom"`

        - `description: string`

          Description of what the tool does, shown to the agent to help it decide when to use the tool.

          minLength: 1

        - `input_schema: BetaManagedAgentsCustomToolInputSchema`

          JSON Schema defining the expected input parameters for the tool.

          - `type: "object"`

          - `properties: optional map[unknown] or null`

          - `required: optional array of string or null`

        - `name: string`

          Unique name for the tool. 1-128 characters; letters, digits, underscores, and hyphens.

          minLength: 1, maxLength: 128, pattern: ^[a-zA-Z0-9_-]{1,128}$

        - `permission_policy: optional BetaManagedAgentsAlwaysAllowPolicy or BetaManagedAgentsAlwaysAskPolicy or BetaManagedAgentsAutoPolicy or null`

          Permission policy for this tool, evaluated by the server for each call. The decision is in `evaluated_permission` on the call's `agent.custom_tool_use` event. On allow the client runs the tool and sends `user.custom_tool_result`. On ask the client first answers with `user.tool_confirmation` naming the event id and, if it allowed the call, runs the tool and sends `user.custom_tool_result` for the same id. On deny the client does not run the tool: the server closes the call with an error result itself, any result the client sends for that id has no effect, and the agent continues. Defaults to always_allow.

          - `BetaManagedAgentsAlwaysAllowPolicy object`

            Tool calls are automatically approved without user confirmation.

          - `BetaManagedAgentsAlwaysAskPolicy object`

            Tool calls require user confirmation before execution.

          - `BetaManagedAgentsAutoPolicy object`

            The server decides each tool call individually: it judges, from the tool, its input, and the session content so far, whether the call is safe to execute or high-risk, and evaluates it to allow when judged safe and to deny when judged high-risk. A call the server cannot reach a judgement on evaluates to ask, or for some causes to deny, for example when the organization is out of credits or has reached a spend limit.

    - `version: optional number`

      The specific `agent` version to use. Omit to use the latest version.

      format: int32

- `environment_id: string`

  ID of the `environment` defining the container configuration for this session.

  minLength: 1, maxLength: 128

- `async_tools: optional BetaManagedAgentsSessionAsyncToolsParams`

  Whether the agent can keep working and respond to messages while its tool calls run. Defaults to disabled. Supported on select models; with `enabled`, session creation fails with an error if the model does not support async tools.

  - `BetaManagedAgentsSessionAsyncToolsEnabledParams object`

    The agent can keep working while its tool calls run.

    - `type: "enabled"`

  - `BetaManagedAgentsSessionAsyncToolsDisabledParams object`

    The agent waits for the results of its tool calls before resuming work.

    - `type: "disabled"`

- `budget: optional BetaManagedAgentsBudgetLimit`

  Enforced spend ceiling for the session. Omit to create an uncapped session. Every model the session can run — the agent's model and each callable agent's model — must have a public list price, or the request is rejected with reason `model_not_budgetable`.

  - `type: "limit"`

  - `max_list_cost: BetaMonetaryAmount`

    Maximum list cost the session may accrue. List price is used regardless of any negotiated discount, so the cap fires at or before the actual charge.

    - `amount: string`

      Amount in minor units of the currency, as an integer decimal string with no leading zeros: "2500" is $25.00 and "50" is fifty cents. A string rather than a number so no float rounding is ever applied.

      maxLength: 19, pattern: ^(0|[1-9]\d*)$

    - `currency: BetaCurrency`

      Uppercase ISO-4217 currency code. `USD` is the only currency currently supported; the accepted set is closed and grows only when a new currency is priced.

- `initial_events: optional array of BetaManagedAgentsUserMessageEventParams or BetaManagedAgentsUserDefineOutcomeEventParams`

  Initial events to send to the `session` at creation, processed in order. Supports `user.message` and `user.define_outcome` events. Maximum 50 events.

  - `BetaManagedAgentsUserMessageEventParams object`

    Parameters for sending a user message to the session.

    - `type: "user.message"`

    - `content: array of BetaManagedAgentsTextBlock or BetaManagedAgentsImageBlock or BetaManagedAgentsDocumentBlock or BetaManagedAgentsRedactedBlock`

      Array of content blocks for the user message.

      - `BetaManagedAgentsTextBlock object`

        Regular text content.

        - `type: "text"`

        - `text: string`

          The text content.

          minLength: 1

      - `BetaManagedAgentsImageBlock object`

        Image content specified directly as base64 data or as a reference via a URL.

        - `type: "image"`

        - `source: BetaManagedAgentsBase64ImageSource or BetaManagedAgentsURLImageSource or BetaManagedAgentsFileImageSource`

          The source of the image data.

          - `BetaManagedAgentsBase64ImageSource object`

            Base64-encoded image data.

            - `type: "base64"`

            - `data: string`

              Base64-encoded image data.

              minLength: 1

            - `media_type: string`

              MIME type of the image (e.g., "image/png", "image/jpeg", "image/gif", "image/webp").

              minLength: 1

          - `BetaManagedAgentsURLImageSource object`

            Image referenced by URL.

            - `type: "url"`

            - `url: string`

              URL of the image to fetch.

              minLength: 1

          - `BetaManagedAgentsFileImageSource object`

            Image referenced by file ID.

            - `type: "file"`

            - `file_id: string`

              ID of a previously uploaded file.

              minLength: 1

      - `BetaManagedAgentsDocumentBlock object`

        Document content, either specified directly as base64 data, as text, or as a reference via a URL.

        - `type: "document"`

        - `source: BetaManagedAgentsBase64DocumentSource or BetaManagedAgentsPlainTextDocumentSource or BetaManagedAgentsURLDocumentSource or BetaManagedAgentsFileDocumentSource`

          The source of the document data.

          - `BetaManagedAgentsBase64DocumentSource object`

            Base64-encoded document data.

            - `type: "base64"`

            - `data: string`

              Base64-encoded document data.

              minLength: 1

            - `media_type: string`

              MIME type of the document (e.g., "application/pdf").

              minLength: 1

          - `BetaManagedAgentsPlainTextDocumentSource object`

            Plain text document content.

            - `type: "text"`

            - `data: string`

              The plain text content.

              minLength: 1

            - `media_type: "text/plain"`

              MIME type of the text content. Must be "text/plain".

          - `BetaManagedAgentsURLDocumentSource object`

            Document referenced by URL.

            - `type: "url"`

            - `url: string`

              URL of the document to fetch.

              minLength: 1

          - `BetaManagedAgentsFileDocumentSource object`

            Document referenced by file ID.

            - `type: "file"`

            - `file_id: string`

              ID of a previously uploaded file.

              minLength: 1

        - `context: optional string or null`

          Additional context about the document for the model.

        - `title: optional string or null`

          The title of the document.

      - `BetaManagedAgentsRedactedBlock object`

        Placeholder for content withheld by Anthropic model policy.

        - `type: "redacted"`

  - `BetaManagedAgentsUserDefineOutcomeEventParams object`

    Parameters for defining an outcome the agent should work toward. The agent begins work on receipt.

    - `type: "user.define_outcome"`

    - `description: string`

      What the agent should produce. This is the task specification.

    - `rubric: BetaManagedAgentsFileRubricParams or BetaManagedAgentsTextRubricParams`

      How to grade the outcome. Text or file reference.

      - `BetaManagedAgentsFileRubricParams object`

        Rubric referenced by a file uploaded via the Files API.

        - `type: "file"`

        - `file_id: string`

          ID of the rubric file.

      - `BetaManagedAgentsTextRubricParams object`

        Rubric content provided inline as text.

        - `type: "text"`

        - `content: string`

          Rubric content. Plain text or markdown — the grader treats it as freeform text. Maximum 262144 characters.

          maxLength: 262144

    - `max_iterations: optional number or null`

      Eval→revision cycles before giving up. Default 3, max 20.

      format: int32

- `metadata: optional map[string]`

  Arbitrary key-value metadata attached to the session. Maximum 16 pairs, keys up to 64 chars, values up to 512 chars.

- `resources: optional array of BetaManagedAgentsGitHubRepositoryResourceParams or BetaManagedAgentsFileResourceParams or BetaManagedAgentsMemoryStoreResourceParam`

  Resources (e.g. repositories, files) to mount into the session's container.

  - `BetaManagedAgentsGitHubRepositoryResourceParams object`

    Mount a GitHub repository into the session's container.

    - `type: "github_repository"`

    - `url: string`

      Github URL of the repository

      minLength: 1, maxLength: 2048

    - `authorization_token: optional string`

      GitHub authorization token used to clone the repository. Required for private repositories; optional for public ones.

      minLength: 1, maxLength: 4096

    - `checkout: optional BetaManagedAgentsBranchCheckout or BetaManagedAgentsCommitCheckout or null`

      Branch or commit to check out. Defaults to the repository's default branch.

      - `BetaManagedAgentsBranchCheckout object`

        - `type: "branch"`

        - `name: string`

          Branch name to check out.

          minLength: 1, maxLength: 255

      - `BetaManagedAgentsCommitCheckout object`

        - `type: "commit"`

        - `sha: string`

          Full commit SHA to check out.

          minLength: 7, maxLength: 64, pattern: ^[0-9a-fA-F]+$

    - `mount_path: optional string or null`

      Mount path in the container. Defaults to `/workspace/<repo-name>`.

      minLength: 1, maxLength: 4096

  - `BetaManagedAgentsFileResourceParams object`

    Mount a file uploaded via the Files API into the session.

    - `type: "file"`

    - `file_id: string`

      ID of a previously uploaded file.

      minLength: 1, maxLength: 128

    - `mount_path: optional string or null`

      Mount path in the container. Defaults to `/mnt/session/uploads/<file_id>`.

      minLength: 1, maxLength: 4096

  - `BetaManagedAgentsMemoryStoreResourceParam object`

    Parameters for attaching a memory store to an agent session.

    - `type: "memory_store"`

    - `memory_store_id: string`

      The memory store ID (memstore_...). Must belong to the caller's organization and workspace.

      pattern: ^memstore_[a-zA-Z0-9_]+$

    - `access: optional "read_write" or "read_only" or null`

      Access mode for the mounted store. Defaults to read_write. read_only mounts the store as a read-only filesystem.

      - `"read_write"`

      - `"read_only"`

    - `instructions: optional string or null`

      Per-attachment guidance for the agent on how to use this store. Rendered into the memory section of the system prompt. Max 4096 chars.

      maxLength: 4096

- `title: optional string or null`

  Human-readable session title.

  maxLength: 500

- `vault_ids: optional array of string`

  Vault IDs for stored credentials the agent can use during the session.

## Returns

- `BetaManagedAgentsSession object`

  A Managed Agents `session`.

  - `type: "session"`

  - `id: string`

  - `agent: BetaManagedAgentsSessionAgent`

    Resolved `agent` definition for a `session`. Snapshot of the `agent` at `session` creation time.

    - `type: "agent"`

    - `id: string`

    - `description: string or null`

    - `execution_identity: BetaManagedAgentsExecutionIdentity`

      Execution principal snapshotted from the agent at session creation. Always present; `{"type": "service_account"}` when runs carry no customer-named principal.

      - `BetaManagedAgentsAWSRoleExecutionIdentity object`

        An AWS IAM role principal as returned in API responses.

        - `type: "aws_role"`

        - `role_arn: string`

          The IAM role's ARN.

      - `BetaManagedAgentsServiceAccountExecutionIdentity object`

        The Anthropic-managed service account as returned in API responses.

        - `type: "service_account"`

    - `mcp_servers: array of BetaManagedAgentsMCPServerURLDefinition`

      - `type: "url"`

      - `name: string`

      - `url: string`

    - `model: BetaManagedAgentsModelConfig`

      Model identifier and configuration.

      - `id: BetaManagedAgentsModel`

        The model that will power your agent.

        See [models](https://docs.anthropic.com/en/docs/models-overview) for additional details and options.

        - `"claude-opus-5-6"`

          Powerful intelligence for coding, knowledge work, and long-running agents

        - `"claude-sonnet-5-6"`

          Efficient model for coding and agents

        - `"claude-fable-5-2"`

          Built for the most ambitious work in coding, enterprise workflows, and the sciences

        - `"claude-haiku-5-5"`

          Fastest model for high-volume, real-time tasks

        - `"claude-sonnet-5-5"`

          Efficient model for coding and agents

        - `"claude-opus-5-5"`

          Powerful intelligence for coding, knowledge work, and long-running agents

        - `"claude-fable-5-1"`

          Frontier intelligence for ambitious tasks across coding, scientific discovery, and enterprise workflows

        - `"claude-sonnet-5"`

          Efficient model for coding and agents

        - `"claude-fable-5"`

          Next generation of intelligence for the hardest knowledge work and coding problems

        - `"claude-opus-5"`

          Powerful intelligence for long-running agents and coding

        - `"claude-opus-4-8"`

          Powerful intelligence for long-running agents and coding

        - `"claude-opus-4-7"`

          Powerful intelligence for long-running agents and coding

        - `"claude-opus-4-6"`

          Powerful intelligence for long-running agents and coding

        - `"claude-sonnet-4-6"`

          Best combination of speed and intelligence

        - `"claude-haiku-4-5"`

        - `"claude-haiku-4-5-20251001"`

        - `"claude-opus-4-5"`

          **Deprecated**: Will reach end-of-life on January 22, 2027. Please migrate to claude-opus-5-5. Visit https://docs.anthropic.com/en/docs/resources/model-deprecations for more information.

          Powerful intelligence for long-running agents and coding

        - `"claude-opus-4-5-20251101"`

          **Deprecated**: Will reach end-of-life on January 22, 2027. Please migrate to claude-opus-5-5. Visit https://docs.anthropic.com/en/docs/resources/model-deprecations for more information.

          Powerful intelligence for long-running agents and coding

        - `string`

      - `effort: optional BetaManagedAgentsEffortLow or BetaManagedAgentsEffortMedium or BetaManagedAgentsEffortHigh or 2 more`

        How hard Claude works on each inference call. One of `low`, `medium`, `high`, `xhigh`, `max`. Always present; resolved to the per-model default at save time when not supplied.

        - `BetaManagedAgentsEffortLow object`

          Low effort. Favors latency over reasoning depth.

          - `type: "low"`

        - `BetaManagedAgentsEffortMedium object`

          Medium effort. Balances latency and reasoning depth.

          - `type: "medium"`

        - `BetaManagedAgentsEffortHigh object`

          High effort. Favors reasoning depth.

          - `type: "high"`

        - `BetaManagedAgentsEffortXHigh object`

          Extra-high effort. Not all models accept this level.

          - `type: "xhigh"`

        - `BetaManagedAgentsEffortMax object`

          Maximum effort. Favors reasoning depth over latency.

          - `type: "max"`

      - `inference_geo: optional string`

        Geographic region for model inference. When unset, requests fall through to the workspace's default_inference_geo.

      - `speed: optional "standard" or "fast"`

        Inference speed mode. `fast` provides significantly faster output token generation at premium pricing. Defaults to `standard`. Not all models support `fast`; invalid combinations are rejected at create time.

        - `"standard"`

        - `"fast"`

    - `multiagent: BetaManagedAgentsSessionMultiagent or null`

      Resolved multiagent orchestration configuration. Null when the agent is single-threaded.

      - `BetaManagedAgentsSessionMultiagentCoordinator object`

        Resolved coordinator topology with full agent definitions for each roster member.

        - `type: "coordinator"`

        - `agents: array of BetaManagedAgentsSessionThreadAgent or BetaManagedAgentsAdvisor`

          Full `agent` definitions the coordinator may spawn as session threads.

          - `BetaManagedAgentsSessionThreadAgent object`

            Resolved `agent` definition for a single `session_thread`. Snapshot of the agent at thread creation time. The multiagent roster is not repeated here; read it from `Session.agent`.

            - `type: "agent"`

            - `id: string`

            - `description: string or null`

            - `execution_identity: BetaManagedAgentsExecutionIdentity`

              Execution principal snapshotted from the agent at session creation. Always present; `{"type": "service_account"}` when runs carry no customer-named principal.

            - `mcp_servers: array of BetaManagedAgentsMCPServerURLDefinition`

              - `type: "url"`

              - `name: string`

              - `url: string`

            - `model: BetaManagedAgentsModelConfig`

              Model identifier and configuration.

            - `name: string`

            - `skills: array of BetaManagedAgentsAnthropicSkill or BetaManagedAgentsCustomSkill`

              - `BetaManagedAgentsAnthropicSkill object`

                A resolved Anthropic-managed skill.

                - `type: "anthropic"`

                - `skill_id: string`

                - `version: string`

              - `BetaManagedAgentsCustomSkill object`

                A resolved user-created custom skill.

                - `type: "custom"`

                - `skill_id: string`

                - `version: string`

            - `system: string or null`

            - `tools: array of BetaManagedAgentsAgentToolset20260401 or BetaManagedAgentsMCPToolset or BetaManagedAgentsCustomTool`

              - `BetaManagedAgentsAgentToolset20260401 object`

                - `type: "agent_toolset_20260401"`

                - `configs: array of BetaManagedAgentsAgentToolConfig`

                  - `BetaManagedAgentsBashToolConfig object`

                    Configuration for the bash tool.

                    - `type: "bash"`

                    - `enabled: boolean`

                    - `name: "bash"`

                    - `permission_policy: BetaManagedAgentsAlwaysAllowPolicy or BetaManagedAgentsAlwaysAskPolicy or BetaManagedAgentsAutoPolicy`

                      Permission policy for tool execution.

                      - `BetaManagedAgentsAlwaysAllowPolicy object`

                        Tool calls are automatically approved without user confirmation.

                        - `type: "always_allow"`

                      - `BetaManagedAgentsAlwaysAskPolicy object`

                        Tool calls require user confirmation before execution.

                        - `type: "always_ask"`

                      - `BetaManagedAgentsAutoPolicy object`

                        The server decides each tool call individually: it judges, from the tool, its input, and the session content so far, whether the call is safe to execute or high-risk, and evaluates it to allow when judged safe and to deny when judged high-risk. A call the server cannot reach a judgement on evaluates to ask, or for some causes to deny, for example when the organization is out of credits or has reached a spend limit.

                        - `type: "auto"`

                  - `BetaManagedAgentsEditToolConfig object`

                    Configuration for the edit tool.

                    - `type: "edit"`

                    - `enabled: boolean`

                    - `name: "edit"`

                    - `permission_policy: BetaManagedAgentsAlwaysAllowPolicy or BetaManagedAgentsAlwaysAskPolicy or BetaManagedAgentsAutoPolicy`

                      Permission policy for tool execution.

                      - `BetaManagedAgentsAlwaysAllowPolicy object`

                        Tool calls are automatically approved without user confirmation.

                      - `BetaManagedAgentsAlwaysAskPolicy object`

                        Tool calls require user confirmation before execution.

                      - `BetaManagedAgentsAutoPolicy object`

                        The server decides each tool call individually: it judges, from the tool, its input, and the session content so far, whether the call is safe to execute or high-risk, and evaluates it to allow when judged safe and to deny when judged high-risk. A call the server cannot reach a judgement on evaluates to ask, or for some causes to deny, for example when the organization is out of credits or has reached a spend limit.

                  - `BetaManagedAgentsReadToolConfig object`

                    Configuration for the read tool.

                    - `type: "read"`

                    - `enabled: boolean`

                    - `name: "read"`

                    - `permission_policy: BetaManagedAgentsAlwaysAllowPolicy or BetaManagedAgentsAlwaysAskPolicy or BetaManagedAgentsAutoPolicy`

                      Permission policy for tool execution.

                      - `BetaManagedAgentsAlwaysAllowPolicy object`

                        Tool calls are automatically approved without user confirmation.

                      - `BetaManagedAgentsAlwaysAskPolicy object`

                        Tool calls require user confirmation before execution.

                      - `BetaManagedAgentsAutoPolicy object`

                        The server decides each tool call individually: it judges, from the tool, its input, and the session content so far, whether the call is safe to execute or high-risk, and evaluates it to allow when judged safe and to deny when judged high-risk. A call the server cannot reach a judgement on evaluates to ask, or for some causes to deny, for example when the organization is out of credits or has reached a spend limit.

                  - `BetaManagedAgentsWriteToolConfig object`

                    Configuration for the write tool.

                    - `type: "write"`

                    - `enabled: boolean`

                    - `name: "write"`

                    - `permission_policy: BetaManagedAgentsAlwaysAllowPolicy or BetaManagedAgentsAlwaysAskPolicy or BetaManagedAgentsAutoPolicy`

                      Permission policy for tool execution.

                      - `BetaManagedAgentsAlwaysAllowPolicy object`

                        Tool calls are automatically approved without user confirmation.

                      - `BetaManagedAgentsAlwaysAskPolicy object`

                        Tool calls require user confirmation before execution.

                      - `BetaManagedAgentsAutoPolicy object`

                        The server decides each tool call individually: it judges, from the tool, its input, and the session content so far, whether the call is safe to execute or high-risk, and evaluates it to allow when judged safe and to deny when judged high-risk. A call the server cannot reach a judgement on evaluates to ask, or for some causes to deny, for example when the organization is out of credits or has reached a spend limit.

                  - `BetaManagedAgentsGlobToolConfig object`

                    Configuration for the glob tool.

                    - `type: "glob"`

                    - `enabled: boolean`

                    - `name: "glob"`

                    - `permission_policy: BetaManagedAgentsAlwaysAllowPolicy or BetaManagedAgentsAlwaysAskPolicy or BetaManagedAgentsAutoPolicy`

                      Permission policy for tool execution.

                      - `BetaManagedAgentsAlwaysAllowPolicy object`

                        Tool calls are automatically approved without user confirmation.

                      - `BetaManagedAgentsAlwaysAskPolicy object`

                        Tool calls require user confirmation before execution.

                      - `BetaManagedAgentsAutoPolicy object`

                        The server decides each tool call individually: it judges, from the tool, its input, and the session content so far, whether the call is safe to execute or high-risk, and evaluates it to allow when judged safe and to deny when judged high-risk. A call the server cannot reach a judgement on evaluates to ask, or for some causes to deny, for example when the organization is out of credits or has reached a spend limit.

                  - `BetaManagedAgentsGrepToolConfig object`

                    Configuration for the grep tool.

                    - `type: "grep"`

                    - `enabled: boolean`

                    - `name: "grep"`

                    - `permission_policy: BetaManagedAgentsAlwaysAllowPolicy or BetaManagedAgentsAlwaysAskPolicy or BetaManagedAgentsAutoPolicy`

                      Permission policy for tool execution.

                      - `BetaManagedAgentsAlwaysAllowPolicy object`

                        Tool calls are automatically approved without user confirmation.

                      - `BetaManagedAgentsAlwaysAskPolicy object`

                        Tool calls require user confirmation before execution.

                      - `BetaManagedAgentsAutoPolicy object`

                        The server decides each tool call individually: it judges, from the tool, its input, and the session content so far, whether the call is safe to execute or high-risk, and evaluates it to allow when judged safe and to deny when judged high-risk. A call the server cannot reach a judgement on evaluates to ask, or for some causes to deny, for example when the organization is out of credits or has reached a spend limit.

                  - `BetaManagedAgentsWebFetchToolConfig object`

                    Configuration for the web_fetch tool.

                    - `type: "web_fetch"`

                    - `enabled: boolean`

                    - `name: "web_fetch"`

                    - `permission_policy: BetaManagedAgentsAlwaysAllowPolicy or BetaManagedAgentsAlwaysAskPolicy or BetaManagedAgentsAutoPolicy`

                      Permission policy for tool execution.

                      - `BetaManagedAgentsAlwaysAllowPolicy object`

                        Tool calls are automatically approved without user confirmation.

                      - `BetaManagedAgentsAlwaysAskPolicy object`

                        Tool calls require user confirmation before execution.

                      - `BetaManagedAgentsAutoPolicy object`

                        The server decides each tool call individually: it judges, from the tool, its input, and the session content so far, whether the call is safe to execute or high-risk, and evaluates it to allow when judged safe and to deny when judged high-risk. A call the server cannot reach a judgement on evaluates to ask, or for some causes to deny, for example when the organization is out of credits or has reached a spend limit.

                    - `url_sources: BetaManagedAgentsWebFetchURLSources or null`

                      Which sources contribute URLs the tool may fetch, always in the object form. Null when not set, which allows every source.

                      - `client_tool_results: BetaManagedAgentsWebFetchURLSourceToolFilter or null`

                        Which custom tools' results contribute URLs that may be fetched. Null when not set, which allows every custom tool's results.

                        - `BetaManagedAgentsWebFetchURLSourceAll object`

                          Every URL from this source may be fetched. This is the default.

                          - `type: "all"`

                        - `BetaManagedAgentsWebFetchURLSourceNone object`

                          This source contributes no URLs that may be fetched.

                          - `type: "none"`

                        - `BetaManagedAgentsWebFetchURLSourceOnly object`

                          Only the named tools' results contribute URLs that may be fetched.

                          - `type: "only"`

                          - `tools: array of BetaManagedAgentsWebFetchURLSourceToolReference`

                            The tools whose results contribute. Between 1 and 128 entries, each with a different name. An empty list is rejected; use "none" to allow no tool's results.

                            - `type: "tool_reference"`

                              Must be "tool_reference".

                            - `name: string`

                              Name of the tool. Compared exactly, so upper and lower case letters are different.

                              minLength: 1, maxLength: 128

                        - `BetaManagedAgentsWebFetchURLSourceExcept object`

                          Every tool's results contribute URLs that may be fetched, except the named tools' results.

                          - `type: "except"`

                          - `tools: array of BetaManagedAgentsWebFetchURLSourceToolReference`

                            The tools whose results do not contribute. Between 1 and 128 entries, each with a different name. An empty list is rejected; use "all" to leave out no tool's results.

                            - `type: "tool_reference"`

                              Must be "tool_reference".

                            - `name: string`

                              Name of the tool. Compared exactly, so upper and lower case letters are different.

                              minLength: 1, maxLength: 128

                      - `server_tool_results: BetaManagedAgentsWebFetchURLSourceToolFilter or null`

                        Which of the web_search and web_fetch tools' results contribute URLs that may be fetched. Null when not set, which allows both.

                      - `user_input: BetaManagedAgentsWebFetchURLSourceUserInput or null`

                        Whether URLs in the text of user messages may be fetched. Null when not set, which allows them.

                        - `BetaManagedAgentsWebFetchURLSourceAll object`

                          Every URL from this source may be fetched. This is the default.

                        - `BetaManagedAgentsWebFetchURLSourceNone object`

                          This source contributes no URLs that may be fetched.

                    - `allowed_domains: optional array of string`

                    - `blocked_domains: optional array of string`

                    - `max_content_tokens: optional number or null`

                      format: int32

                  - `BetaManagedAgentsWebSearchToolConfig object`

                    Configuration for the web_search tool.

                    - `type: "web_search"`

                    - `enabled: boolean`

                    - `name: "web_search"`

                    - `permission_policy: BetaManagedAgentsAlwaysAllowPolicy or BetaManagedAgentsAlwaysAskPolicy or BetaManagedAgentsAutoPolicy`

                      Permission policy for tool execution.

                      - `BetaManagedAgentsAlwaysAllowPolicy object`

                        Tool calls are automatically approved without user confirmation.

                      - `BetaManagedAgentsAlwaysAskPolicy object`

                        Tool calls require user confirmation before execution.

                      - `BetaManagedAgentsAutoPolicy object`

                        The server decides each tool call individually: it judges, from the tool, its input, and the session content so far, whether the call is safe to execute or high-risk, and evaluates it to allow when judged safe and to deny when judged high-risk. A call the server cannot reach a judgement on evaluates to ask, or for some causes to deny, for example when the organization is out of credits or has reached a spend limit.

                    - `allowed_domains: optional array of string`

                    - `blocked_domains: optional array of string`

                    - `user_location: optional BetaManagedAgentsUserLocation or null`

                      Approximate user location for search result localization.

                      - `type: "approximate"`

                        Location precision. Only "approximate" is supported.

                      - `city: optional string or null`

                        City name.

                        minLength: 1, maxLength: 255

                      - `country: optional string or null`

                        Two-letter ISO 3166-1 country code, uppercase.

                        pattern: ^[A-Z]{2}$

                      - `region: optional string or null`

                        Region or state name.

                        minLength: 1, maxLength: 255

                      - `timezone: optional string or null`

                        IANA timezone identifier, e.g. "America/Los_Angeles".

                        minLength: 1, maxLength: 255

                - `default_config: BetaManagedAgentsAgentToolsetDefaultConfig`

                  Resolved default configuration for agent tools.

                  - `enabled: boolean`

                  - `permission_policy: BetaManagedAgentsAlwaysAllowPolicy or BetaManagedAgentsAlwaysAskPolicy or BetaManagedAgentsAutoPolicy`

                    Permission policy for tool execution.

                    - `BetaManagedAgentsAlwaysAllowPolicy object`

                      Tool calls are automatically approved without user confirmation.

                    - `BetaManagedAgentsAlwaysAskPolicy object`

                      Tool calls require user confirmation before execution.

                    - `BetaManagedAgentsAutoPolicy object`

                      The server decides each tool call individually: it judges, from the tool, its input, and the session content so far, whether the call is safe to execute or high-risk, and evaluates it to allow when judged safe and to deny when judged high-risk. A call the server cannot reach a judgement on evaluates to ask, or for some causes to deny, for example when the organization is out of credits or has reached a spend limit.

              - `BetaManagedAgentsMCPToolset object`

                - `type: "mcp_toolset"`

                - `configs: array of BetaManagedAgentsMCPToolConfig`

                  - `enabled: boolean`

                  - `name: string`

                  - `permission_policy: BetaManagedAgentsAlwaysAllowPolicy or BetaManagedAgentsAlwaysAskPolicy or BetaManagedAgentsAutoPolicy`

                    Permission policy for tool execution.

                    - `BetaManagedAgentsAlwaysAllowPolicy object`

                      Tool calls are automatically approved without user confirmation.

                    - `BetaManagedAgentsAlwaysAskPolicy object`

                      Tool calls require user confirmation before execution.

                    - `BetaManagedAgentsAutoPolicy object`

                      The server decides each tool call individually: it judges, from the tool, its input, and the session content so far, whether the call is safe to execute or high-risk, and evaluates it to allow when judged safe and to deny when judged high-risk. A call the server cannot reach a judgement on evaluates to ask, or for some causes to deny, for example when the organization is out of credits or has reached a spend limit.

                - `default_config: BetaManagedAgentsMCPToolsetDefaultConfig`

                  Resolved default configuration for all tools from an MCP server.

                  - `enabled: boolean`

                  - `permission_policy: BetaManagedAgentsAlwaysAllowPolicy or BetaManagedAgentsAlwaysAskPolicy or BetaManagedAgentsAutoPolicy`

                    Permission policy for tool execution.

                    - `BetaManagedAgentsAlwaysAllowPolicy object`

                      Tool calls are automatically approved without user confirmation.

                    - `BetaManagedAgentsAlwaysAskPolicy object`

                      Tool calls require user confirmation before execution.

                    - `BetaManagedAgentsAutoPolicy object`

                      The server decides each tool call individually: it judges, from the tool, its input, and the session content so far, whether the call is safe to execute or high-risk, and evaluates it to allow when judged safe and to deny when judged high-risk. A call the server cannot reach a judgement on evaluates to ask, or for some causes to deny, for example when the organization is out of credits or has reached a spend limit.

                - `mcp_server_name: string`

              - `BetaManagedAgentsCustomTool object`

                A custom tool as returned in API responses.

                - `type: "custom"`

                - `description: string`

                - `input_schema: BetaManagedAgentsCustomToolInputSchema`

                  JSON Schema for custom tool input parameters.

                  - `type: "object"`

                  - `properties: optional map[unknown] or null`

                  - `required: optional array of string or null`

                - `name: string`

                - `permission_policy: optional BetaManagedAgentsAlwaysAllowPolicy or BetaManagedAgentsAlwaysAskPolicy or BetaManagedAgentsAutoPolicy`

                  Permission policy for this tool. Can be absent when none was set, which means always_allow.

                  - `BetaManagedAgentsAlwaysAllowPolicy object`

                    Tool calls are automatically approved without user confirmation.

                  - `BetaManagedAgentsAlwaysAskPolicy object`

                    Tool calls require user confirmation before execution.

                  - `BetaManagedAgentsAutoPolicy object`

                    The server decides each tool call individually: it judges, from the tool, its input, and the session content so far, whether the call is safe to execute or high-risk, and evaluates it to allow when judged safe and to deny when judged high-risk. A call the server cannot reach a judgement on evaluates to ask, or for some causes to deny, for example when the organization is out of credits or has reached a spend limit.

            - `version: number`

              format: int32

          - `BetaManagedAgentsAdvisor object`

            Platform advisor roster entry: a model the session's primary thread may consult mid-turn.

            - `type: "advisor"`

            - `model: string`

              The advisor model id.

      - `BetaManagedAgentsSessionMultiagent20261001 object`

        Resolved multiagent configuration with three members, as copied to the `session` at creation.

        - `type: "multiagent_20261001"`

        - `advisor: BetaManagedAgentsMultiagentAdvisor`

          Whether the session's primary thread can consult an advisor model.

          - `BetaManagedAgentsMultiagentAdvisorEnabled object`

            The session's primary thread can consult `model` mid-turn.

            - `type: "enabled"`

            - `model: string`

              The advisor model id.

          - `BetaManagedAgentsMultiagentAdvisorDisabled object`

            The agent has no advisor.

            - `type: "disabled"`

        - `subagents: BetaManagedAgentsSessionMultiagentSubagents`

          Whether the agent can spawn session threads.

          - `BetaManagedAgentsSessionMultiagentSubagentsEnabled object`

            The agent can spawn session threads.

            - `type: "enabled"`

            - `inline_agents: BetaManagedAgentsMultiagentInlineAgents`

              Whether the agent can define inline agents, which are not saved, when it spawns session threads.

              - `BetaManagedAgentsMultiagentInlineAgentsEnabled object`

                The agent can define inline agents.

                - `type: "enabled"`

              - `BetaManagedAgentsMultiagentInlineAgentsDisabled object`

                The agent cannot define inline agents.

                - `type: "disabled"`

            - `predefined_agents: array of BetaManagedAgentsSessionThreadAgent`

              Full `agent` definitions of the predefined agents, which are saved agents that this agent can spawn as session threads.

              - `type: "agent"`

              - `id: string`

              - `description: string or null`

              - `execution_identity: BetaManagedAgentsExecutionIdentity`

                Execution principal snapshotted from the agent at session creation. Always present; `{"type": "service_account"}` when runs carry no customer-named principal.

              - `mcp_servers: array of BetaManagedAgentsMCPServerURLDefinition`

              - `model: BetaManagedAgentsModelConfig`

                Model identifier and configuration.

              - `name: string`

              - `skills: array of BetaManagedAgentsAnthropicSkill or BetaManagedAgentsCustomSkill`

              - `system: string or null`

              - `tools: array of BetaManagedAgentsAgentToolset20260401 or BetaManagedAgentsMCPToolset or BetaManagedAgentsCustomTool`

              - `version: number`

                format: int32

          - `BetaManagedAgentsMultiagentSubagentsDisabled object`

            The agent cannot spawn session threads.

            - `type: "disabled"`

        - `workflows: BetaManagedAgentsSessionMultiagentWorkflows`

          Whether the agent can start workflow runs.

          - `BetaManagedAgentsSessionMultiagentWorkflowsEnabled object`

            The agent can start workflow runs.

            - `type: "enabled"`

            - `inline_agents: BetaManagedAgentsMultiagentInlineAgents`

              Whether a run's plan can define inline agents, which are not saved.

            - `predefined_agents: array of BetaManagedAgentsSessionThreadAgent`

              Full `agent` definitions of the predefined agents, which are saved agents that a run's plan can use.

              - `type: "agent"`

              - `id: string`

              - `description: string or null`

              - `execution_identity: BetaManagedAgentsExecutionIdentity`

                Execution principal snapshotted from the agent at session creation. Always present; `{"type": "service_account"}` when runs carry no customer-named principal.

              - `mcp_servers: array of BetaManagedAgentsMCPServerURLDefinition`

              - `model: BetaManagedAgentsModelConfig`

                Model identifier and configuration.

              - `name: string`

              - `skills: array of BetaManagedAgentsAnthropicSkill or BetaManagedAgentsCustomSkill`

              - `system: string or null`

              - `tools: array of BetaManagedAgentsAgentToolset20260401 or BetaManagedAgentsMCPToolset or BetaManagedAgentsCustomTool`

              - `version: number`

                format: int32

          - `BetaManagedAgentsMultiagentWorkflowsDisabled object`

            The agent cannot start workflow runs.

            - `type: "disabled"`

    - `name: string`

    - `skills: array of BetaManagedAgentsAnthropicSkill or BetaManagedAgentsCustomSkill`

      - `BetaManagedAgentsAnthropicSkill object`

        A resolved Anthropic-managed skill.

      - `BetaManagedAgentsCustomSkill object`

        A resolved user-created custom skill.

    - `system: string or null`

    - `tools: array of BetaManagedAgentsAgentToolset20260401 or BetaManagedAgentsMCPToolset or BetaManagedAgentsCustomTool`

      - `BetaManagedAgentsAgentToolset20260401 object`

      - `BetaManagedAgentsMCPToolset object`

      - `BetaManagedAgentsCustomTool object`

        A custom tool as returned in API responses.

    - `version: number`

      format: int32

  - `archived_at: string or null`

    When the session was archived. Null if not archived.

    format: date-time

  - `async_tools: BetaManagedAgentsSessionAsyncTools`

    Whether the agent can keep working and respond to messages while its tool calls run.

    - `BetaManagedAgentsSessionAsyncToolsEnabled object`

      The agent can keep working while its tool calls run.

      - `type: "enabled"`

    - `BetaManagedAgentsSessionAsyncToolsDisabled object`

      The agent waits for the results of its tool calls before resuming work.

      - `type: "disabled"`

  - `budget: BetaManagedAgentsBudgetLimit or null`

    The session's enforced spend ceiling, or null when no budget is set.

    - `type: "limit"`

    - `max_list_cost: BetaMonetaryAmount`

      Maximum list cost the session may accrue. List price is used regardless of any negotiated discount, so the cap fires at or before the actual charge.

      - `amount: string`

        Amount in minor units of the currency, as an integer decimal string with no leading zeros: "2500" is $25.00 and "50" is fifty cents. A string rather than a number so no float rounding is ever applied.

        maxLength: 19, pattern: ^(0|[1-9]\d*)$

      - `currency: BetaCurrency`

        Uppercase ISO-4217 currency code. `USD` is the only currency currently supported; the accepted set is closed and grows only when a new currency is priced.

  - `created_at: string`

    A timestamp in RFC 3339 format

    format: date-time

  - `environment_id: string`

  - `metadata: map[string]`

  - `outcome_evaluations: array of BetaManagedAgentsOutcomeEvaluationResource`

    Per-outcome evaluation state. One entry per `define_outcome` event sent to the session.

    - `type: "outcome_evaluation"`

    - `completed_at: string or null`

      When the outcome reached a terminal result. Null while `pending`/`running`/`evaluating`.

      format: date-time

    - `description: string`

      What the agent should produce.

    - `explanation: string or null`

      Grader's verdict text from the most recent evaluation. For `satisfied`, explains why criteria are met; for `needs_revision` (intermediate), what's missing; for `failed`, why unrecoverable.

    - `iteration: number`

      0-indexed revision cycle the outcome is currently on.

      format: int32

    - `outcome_id: string`

      Server-generated outc_ ID for this outcome.

    - `result: string`

      Current evaluation state. `pending` before the agent begins work; `running` while producing or revising; `evaluating` while the grader scores; `satisfied`/`max_iterations_reached`/`failed`/`interrupted` are terminal.

  - `resources: array of BetaManagedAgentsSessionResource`

    - `BetaManagedAgentsGitHubRepositoryResource object`

      - `type: "github_repository"`

      - `id: string`

      - `created_at: string`

        A timestamp in RFC 3339 format

        format: date-time

      - `mount_path: string`

      - `updated_at: string`

        A timestamp in RFC 3339 format

        format: date-time

      - `url: string`

      - `checkout: optional BetaManagedAgentsBranchCheckout or BetaManagedAgentsCommitCheckout or null`

        - `BetaManagedAgentsBranchCheckout object`

          - `type: "branch"`

          - `name: string`

            Branch name to check out.

            minLength: 1, maxLength: 255

        - `BetaManagedAgentsCommitCheckout object`

          - `type: "commit"`

          - `sha: string`

            Full commit SHA to check out.

            minLength: 7, maxLength: 64, pattern: ^[0-9a-fA-F]+$

    - `BetaManagedAgentsFileResource object`

      - `type: "file"`

      - `id: string`

      - `created_at: string`

        A timestamp in RFC 3339 format

        format: date-time

      - `file_id: string`

      - `mount_path: string`

      - `updated_at: string`

        A timestamp in RFC 3339 format

        format: date-time

    - `BetaManagedAgentsMemoryStoreResource object`

      A memory store attached to an agent session.

      - `type: "memory_store"`

      - `memory_store_id: string`

        The memory store ID (memstore_...). Must belong to the caller's organization and workspace.

        pattern: ^memstore_[a-zA-Z0-9_]+$

      - `access: optional "read_write" or "read_only" or null`

        Access mode for the mounted store. Defaults to `read_write`. `read_only` mounts the store as a read-only filesystem.

        - `"read_write"`

        - `"read_only"`

      - `description: optional string`

        Description of the memory store, snapshotted at attach time. Rendered into the agent's system prompt. Empty string when the store has no description.

      - `instructions: optional string or null`

        Per-attachment guidance for the agent on how to use this store. Rendered into the memory section of the system prompt. Max 4096 chars.

        maxLength: 4096

      - `mount_path: optional string or null`

        Filesystem path where the store is mounted in the session container, e.g. /mnt/memory/user-preferences. Derived from the store's name. Output-only.

      - `name: optional string or null`

        Display name of the memory store, snapshotted at attach time. Later edits to the store's name do not propagate to this resource.

  - `stats: BetaManagedAgentsSessionStats`

    Timing statistics for the session.

    - `active_seconds: optional number`

      Cumulative time in seconds the session spent in `running` status. Excludes idle time.

      format: double

    - `duration_seconds: optional number`

      Elapsed time since session creation in seconds. For terminated sessions, frozen at the final update.

      format: double

  - `status: "rescheduling" or "running" or "idle" or "terminated"`

    - `"rescheduling"`

      Transient error occurred, retrying automatically.

    - `"running"`

      Agent is actively executing.

    - `"idle"`

      Agent is waiting for input, including user messages or tool confirmations. Sessions start in idle.

    - `"terminated"`

      Session has ended, either due to an error or completion.

  - `title: string or null`

  - `updated_at: string`

    A timestamp in RFC 3339 format

    format: date-time

  - `usage: BetaManagedAgentsSessionUsage`

    Cumulative token usage for the session.

    - `active_seconds: optional number`

      Cumulative time in seconds during which the session had at least one thread in running status. Overlapping activity from concurrent threads is counted once, unlike `stats.active_seconds`, which sums each thread's own active time. This is the duration the session's runtime cost is priced on.

      format: double

    - `cache_creation: optional BetaManagedAgentsCacheCreationUsage`

      Tokens used to create prompt cache entries, broken down by cache TTL.

      - `ephemeral_1h_input_tokens: optional number`

        Tokens used to create 1-hour ephemeral cache entries.

        format: int64

      - `ephemeral_5m_input_tokens: optional number`

        Tokens used to create 5-minute ephemeral cache entries.

        format: int64

    - `cache_read_input_tokens: optional number`

      Total tokens read from prompt cache.

      format: int64

    - `input_tokens: optional number`

      Total input tokens consumed across all turns.

      format: int64

    - `list_cost: optional BetaMonetaryAmount or null`

      Cumulative list cost of the session across all turns, priced at public list rates. Absent until cost tracking is available for the session.

    - `output_tokens: optional number`

      Total output tokens generated across all turns.

      format: int64

    - `server_tool_use: optional BetaManagedAgentsServerToolUsage or null`

      Cumulative server-executed tool usage across all turns. Absent until server-tool tracking is available for the session.

      - `web_fetch_requests: optional number`

        Number of server-executed web fetch requests.

        format: int32

      - `web_search_requests: optional number`

        Number of server-executed web search requests.

        format: int32

  - `vault_ids: array of string`

    Vault IDs attached to the session at creation. Empty when no vaults were supplied.

  - `deployment_id: optional string or null`

    Deployment ID when the session was created from a deployment reference. Null otherwise.

## Example

```bash
curl https://api.anthropic.com/v1/sessions \
    -H 'Content-Type: application/json' \
    -H 'anthropic-version: 2026-10-21' \
    -H 'anthropic-beta: managed-agents-2026-04-01' \
    -H "Authorization: Bearer $ANTHROPIC_API_KEY" \
    -d '{
          "agent": "agent_011CZkYpogX7uDKUyvBTophP",
          "environment_id": "env_011CZkZ9X2dpNyB7HsEFoRfW",
          "initial_events": [
            {
              "content": [
                {
                  "text": "Where is my order #1234?",
                  "type": "text"
                }
              ],
              "type": "user.message"
            }
          ],
          "title": "Order #1234 inquiry"
        }'
```

### Response (200)

```json
{
  "id": "sesn_011CZkZAtmR3yMPDzynEDxu7",
  "agent": {
    "id": "agent_011CZkYpogX7uDKUyvBTophP",
    "description": "A general-purpose starter agent.",
    "execution_identity": {
      "type": "service_account"
    },
    "mcp_servers": [
      {
        "name": "example-mcp",
        "type": "url",
        "url": "https://example-server.modelcontextprotocol.io/sse"
      }
    ],
    "model": {
      "id": "claude-opus-5-5",
      "effort": {
        "type": "low"
      },
      "inference_geo": "inference_geo",
      "speed": "standard"
    },
    "multiagent": null,
    "name": "My First Agent",
    "skills": [
      {
        "skill_id": "xlsx",
        "type": "anthropic",
        "version": "1"
      },
      {
        "skill_id": "skill_011CZkZFNu9hAbo3jZPRgTmx",
        "type": "custom",
        "version": "2"
      }
    ],
    "system": "You are a general-purpose agent that can research, write code, run commands, and use connected tools to complete the user's task end to end.",
    "tools": [
      {
        "configs": [],
        "default_config": {
          "enabled": true,
          "permission_policy": {
            "type": "always_ask"
          }
        },
        "type": "agent_toolset_20260401"
      }
    ],
    "type": "agent",
    "version": 1
  },
  "archived_at": null,
  "async_tools": {
    "type": "disabled"
  },
  "budget": null,
  "created_at": "2026-03-15T10:00:00Z",
  "environment_id": "env_011CZkZ9X2dpNyB7HsEFoRfW",
  "metadata": {},
  "outcome_evaluations": [
    {
      "completed_at": "2026-03-15T10:02:31Z",
      "description": "Produce a 2-page summary as summary.md",
      "explanation": "All five sections present with inline citations.",
      "iteration": 0,
      "outcome_id": "outc_011CZkZRSw2kEfs6ncTVmjxP",
      "result": "satisfied",
      "type": "outcome_evaluation"
    }
  ],
  "resources": [
    {
      "id": "sesrsc_011CZkZBJq5dWxk9fVLNcPht",
      "created_at": "2026-03-15T10:00:00Z",
      "file_id": "file_011CNha8iCJcU1wXNR6q4V8w",
      "mount_path": "/uploads/receipt.pdf",
      "type": "file",
      "updated_at": "2026-03-15T10:00:00Z"
    },
    {
      "id": "sesrsc_011CZkZCKr6eXym1gWMPdQiu",
      "created_at": "2026-03-15T10:00:00Z",
      "mount_path": "/workspace/example-repo",
      "type": "github_repository",
      "updated_at": "2026-03-15T10:00:00Z",
      "url": "https://github.com/example-org/example-repo",
      "checkout": {
        "name": "main",
        "type": "branch"
      }
    }
  ],
  "stats": {
    "active_seconds": 0,
    "duration_seconds": 0
  },
  "status": "idle",
  "title": "Order #1234 inquiry",
  "type": "session",
  "updated_at": "2026-03-15T10:00:00Z",
  "usage": {
    "active_seconds": 0,
    "cache_creation": {
      "ephemeral_1h_input_tokens": 0,
      "ephemeral_5m_input_tokens": 0
    },
    "cache_read_input_tokens": 0,
    "input_tokens": 0,
    "list_cost": {
      "amount": "2500",
      "currency": "USD"
    },
    "output_tokens": 0,
    "server_tool_use": {
      "web_fetch_requests": 0,
      "web_search_requests": 3
    }
  },
  "vault_ids": [
    "vlt_011CZkZDLs7fYzm1hXNPeRjv"
  ],
  "deployment_id": "deployment_id"
}
```

## Example (Claude Platform on AWS)

```bash
curl https://aws-external-anthropic.$AWS_REGION.api.aws/v1/sessions \
    -H 'Content-Type: application/json' \
    -H 'anthropic-version: 2026-10-21' \
    -H 'anthropic-beta: managed-agents-2026-04-01' \
    --aws-sigv4 "aws:amz:$AWS_REGION:aws-external-anthropic" \
    --user "$AWS_ACCESS_KEY_ID:$AWS_SECRET_ACCESS_KEY" \
    -H "x-amz-security-token: $AWS_SESSION_TOKEN" \
    -H "anthropic-workspace-id: $ANTHROPIC_AWS_WORKSPACE_ID" \
    -d '{
          "agent": "agent_011CZkYpogX7uDKUyvBTophP",
          "environment_id": "env_011CZkZ9X2dpNyB7HsEFoRfW",
          "initial_events": [
            {
              "content": [
                {
                  "text": "Where is my order #1234?",
                  "type": "text"
                }
              ],
              "type": "user.message"
            }
          ],
          "title": "Order #1234 inquiry"
        }'
```

## Example (Google Cloud, Anthropic managed)

```bash
curl https://claude.googleapis.com/v1/projects/$ANTHROPIC_GOOGLE_CLOUD_PROJECT/locations/global/workspaces/$ANTHROPIC_GOOGLE_CLOUD_WORKSPACE_ID/invoke/v1/sessions \
    -H 'Content-Type: application/json' \
    -H 'anthropic-version: 2026-10-21' \
    -H 'anthropic-beta: managed-agents-2026-04-01' \
    -H "Authorization: Bearer $(gcloud auth application-default print-access-token)" \
    -d '{
          "agent": "agent_011CZkYpogX7uDKUyvBTophP",
          "environment_id": "env_011CZkZ9X2dpNyB7HsEFoRfW",
          "initial_events": [
            {
              "content": [
                {
                  "text": "Where is my order #1234?",
                  "type": "text"
                }
              ],
              "type": "user.message"
            }
          ],
          "title": "Order #1234 inquiry"
        }'
```