---
title: Create Skill
url: https://platform.claude.com/docs/en/api/beta/skills/create
---

# Create Skill

**POST** `/v1/skills`

Create Skill

## Headers

- `"anthropic-version": optional string`

  The version of the Claude API you want to use.

  Read more about versioning and our version history [here](https://platform.claude.com/docs/en/api/versioning?sdk=http).

- `"anthropic-beta": optional array of AnthropicBeta`

  Optional header to specify the beta version(s) you want to use.

  - `string`

  - `"computer-use-2024-10-22"`

  - `"computer-use-2025-01-24"`

  - `"output-128k-2025-02-19"`

  - `"mcp-client-2025-04-04"`

  - `"mcp-client-2025-11-20"`

  - `"dev-full-thinking-2025-05-14"`

  - `"interleaved-thinking-2025-05-14"`

  - `"code-execution-2025-05-22"`

  - `"context-1m-2025-08-07"`

  - `"context-management-2025-06-27"`

  - `"model-context-window-exceeded-2025-08-26"`

  - `"fast-mode-2026-02-01"`

  - `"output-300k-2026-03-24"`

  - `"user-profiles-2026-03-24"`

  - `"user-profiles-2026-08-18"`

  - `"user-profiles-2026-09-04"`

  - `"advisor-tool-2026-03-01"`

  - `"managed-agents-2026-04-01"`

  - `"dreaming-2026-04-21"`

  - `"thinking-token-count-2026-05-13"`

  - `"server-side-fallback-2026-06-01"`

  - `"server-side-fallback-2026-07-01"`

  - `"fallback-credit-2026-06-01"`

  - `"fallback-credit-2026-07-01"`

  - `"agent-memory-2026-07-22"`

  - `"mid-conversation-tool-changes-2026-07-01"`

  - `"compact-2026-01-12"`

  - `"computer-use-2025-11-24"`

  - `"mcp-tunnels-2026-06-22"`

  - `"structured-outputs-2025-11-13"`

  - `"task-budgets-2026-03-13"`

  - `"thinking-display-updates-2026-08-18"`

  - `"mid-conversation-output-config-2026-07-01"`

  - `"thinking-binding-controls-2026-08-01"`

  - `"mid-conversation-system-clear-at-2026-08-21"`

  - `"compact-2026-09-04"`

  - `"inline-tools-2026-09-15"`

  - `"mcp-client-2026-09-15"`

  - `"ce-plugins-2026-09-01"`

  - `"spend-limit-reads-2026-09-26"`

  - `"telemetry-destinations-2026-08-11"`

  - `"webhooks-2026-10-07"`

  - `"admin-user-sign-out-2026-10-08"`

  - `"message-threads-2026-08-12"`

  - `"analytics-usage-cost-2026-08-24"`

  - `"experimental-claude-tag-2026-10-21"`

  - `"admin-ip-allowlist-2026-10-22"`

  - `"ce-claude-code-managed-settings-2026-10-06"`

  - `"ce-connectors-2026-09-16"`

  - `"ce-project-tags-2026-10-09"`

  - `"efs-2026-10-01"`

  - `"google-managed-data-controls-2026-09-01"`

  - `"mcp-client-2026-11-21"`

  - `"platform-efs-attestation-2026-11-05"`

  - `"resumption-2026-10-08"`

  - `"thinking-display-titles-2026-12-01"`

  - `"user-profiles-billing-2026-10-01"`

- `"anthropic-workspace-id": optional string`

  Optional header to select the Workspace for this request. The value is a Workspace ID (for example, `wrkspc_011CZkZaBF1tNoB5wlCeusgy`).

  Only needed for credentials that can act on more than one Workspace. A credential that belongs to a specific Workspace may omit it; if sent, it must match that Workspace.

## Body parameters (form-data)

- `"files[]": array of file`

  Files to upload for the skill.

  All files must be in the same top-level directory and must include a SKILL.md file at the root of that directory.

- `display_name: optional string or null`

  Human-readable, single-line label for the Skill. Maximum 255 characters.
  Always set: derived from the SKILL.md frontmatter `name` when omitted at
  creation. Not unique.

## Returns

- `BetaSkill object`

  - `type: "skill"`

    Object type.

    For Skills, this is always `"skill"`.

    default: skill

  - `id: string`

    Unique identifier for the skill.

    The format and length of IDs may change over time.

  - `created_at: string`

    ISO 8601 timestamp of when the skill was created.

    format: date-time

  - `display_name: string`

    Human-readable, single-line label for the Skill. Maximum 255 characters.
    Always set: derived from the SKILL.md frontmatter `name` when omitted at
    creation. Not unique.

  - `latest_version_id: string`

    ID of the newest Skill Version — what `latest` references resolve to. Always set: a Skill holds at least one version.

  - `source: BetaSkillSource`

    Where the Skill comes from.

    Possible values:

    * `"custom"`: authored by the platform user; private to their workspace
    * `"anthropic"`: published by Anthropic; shared and read-only
    * `"anthropic_example"`: Anthropic-published sample Skill
    * `"plugin"`: resolved from an installed plugin

    - `type: "custom" or "anthropic" or "anthropic_example" or "plugin"`

      Where the Skill comes from.

      Possible values:

      * `"custom"`: authored by the platform user; private to their workspace
      * `"anthropic"`: published by Anthropic; shared and read-only
      * `"anthropic_example"`: Anthropic-published sample Skill
      * `"plugin"`: resolved from an installed plugin

      - `"custom"`

      - `"anthropic"`

      - `"anthropic_example"`

      - `"plugin"`

  - `updated_at: string`

    ISO 8601 timestamp of when the skill was last updated.

    format: date-time

## Errors

Any method can also return the general [HTTP errors](https://platform.claude.com/docs/en/api/errors?sdk=http).

Each code below is the value of `error.details.error_code` in the response body.

- `claude_code_key_creator_not_member` (HTTP status 400)

  The API key belongs to the Claude Code workspace, and the user who created it is no longer a member of the organization or of that workspace.

- `cmek_key_disabled` (HTTP status 400)

  The workspace's customer-managed encryption key is disabled or revoked. Re-enable the key, then retry.

- `cmek_key_network_blocked` (HTTP status 400)

  The key management service's network access controls blocked the request to the workspace's customer-managed encryption key. The key itself may be healthy.

- `organization_on_hold` (HTTP status 400)

  Anthropic has disabled the organization for trust and safety reasons. An organization disabled for any other reason, such as billing, does not get this code. `appeal_url`, when present, is where the organization can appeal.

- `storage_quota_exceeded` (HTTP status 400)

  The organization's file storage quota is exhausted. Delete files to free up space, then retry the upload.

- `cmek_context_unavailable` (HTTP status 503)

  The workspace's encryption settings could not be read, so the request was refused. Retry in a few minutes.

## Example

```bash
curl https://api.anthropic.com/v1/skills \
    -H 'Content-Type: multipart/form-data' \
    -H 'anthropic-version: 2026-10-21' \
    -H "Authorization: Bearer $ANTHROPIC_API_KEY" \
    -F 'files[]=@/path/to/file'
```

### Response (200)

```json
{
  "id": "skill_01JAbcdefghijklmnopqrstuvw",
  "created_at": "2024-10-30T23:58:27.427722Z",
  "display_name": "display_name",
  "latest_version_id": "latest_version_id",
  "source": {
    "type": "custom"
  },
  "type": "skill",
  "updated_at": "2024-10-30T23:58:27.427722Z"
}
```

## Example (Claude Platform on AWS)

```bash
curl https://aws-external-anthropic.$AWS_REGION.api.aws/v1/skills \
    -H 'Content-Type: multipart/form-data' \
    -H 'anthropic-version: 2026-10-21' \
    -H "Authorization: Bearer $ANTHROPIC_AWS_API_KEY" \
    -H "anthropic-workspace-id: $ANTHROPIC_AWS_WORKSPACE_ID" \
    -F 'files[]=@/path/to/file'
```

## Example (Google Cloud, Anthropic managed)

```bash
curl https://claude.googleapis.com/v1/projects/$ANTHROPIC_GOOGLE_CLOUD_PROJECT/locations/global/workspaces/$ANTHROPIC_GOOGLE_CLOUD_WORKSPACE_ID/invoke/v1/skills \
    -H 'Content-Type: multipart/form-data' \
    -H 'anthropic-version: 2026-10-21' \
    -H "Authorization: Bearer $(gcloud auth application-default print-access-token)" \
    -F 'files[]=@/path/to/file'
```

## Example (Microsoft Foundry)

```bash
curl https://$ANTHROPIC_FOUNDRY_RESOURCE.services.ai.azure.com/anthropic/v1/skills \
    -H 'Content-Type: multipart/form-data' \
    -H 'anthropic-version: 2026-10-21' \
    -H "api-key: $ANTHROPIC_FOUNDRY_API_KEY" \
    -F 'files[]=@/path/to/file'
```