---
title: Create Skill Version
url: https://platform.claude.com/docs/en/api/beta/skills/versions/create
---

# Create Skill Version

**POST** `/v1/skills/{skill_id}/versions`

Create Skill Version

## Path parameters

- `skill_id: string`

  Unique identifier for the skill.

  The format and length of IDs may change over time.

## Headers

- `"anthropic-version": optional string`

  The version of the Claude API you want to use.

  Read more about versioning and our version history [here](https://platform.claude.com/docs/en/api/versioning?sdk=http).

- `"anthropic-beta": optional array of AnthropicBeta`

  Optional header to specify the beta version(s) you want to use.

  - `string`

  - `"computer-use-2024-10-22"`

  - `"computer-use-2025-01-24"`

  - `"output-128k-2025-02-19"`

  - `"mcp-client-2025-04-04"`

  - `"mcp-client-2025-11-20"`

  - `"dev-full-thinking-2025-05-14"`

  - `"interleaved-thinking-2025-05-14"`

  - `"code-execution-2025-05-22"`

  - `"context-1m-2025-08-07"`

  - `"context-management-2025-06-27"`

  - `"model-context-window-exceeded-2025-08-26"`

  - `"fast-mode-2026-02-01"`

  - `"output-300k-2026-03-24"`

  - `"user-profiles-2026-03-24"`

  - `"user-profiles-2026-08-18"`

  - `"user-profiles-2026-09-04"`

  - `"advisor-tool-2026-03-01"`

  - `"managed-agents-2026-04-01"`

  - `"dreaming-2026-04-21"`

  - `"thinking-token-count-2026-05-13"`

  - `"server-side-fallback-2026-06-01"`

  - `"server-side-fallback-2026-07-01"`

  - `"fallback-credit-2026-06-01"`

  - `"fallback-credit-2026-07-01"`

  - `"agent-memory-2026-07-22"`

  - `"mid-conversation-tool-changes-2026-07-01"`

  - `"compact-2026-01-12"`

  - `"computer-use-2025-11-24"`

  - `"mcp-tunnels-2026-06-22"`

  - `"structured-outputs-2025-11-13"`

  - `"task-budgets-2026-03-13"`

  - `"thinking-display-updates-2026-08-18"`

  - `"mid-conversation-output-config-2026-07-01"`

  - `"thinking-binding-controls-2026-08-01"`

  - `"mid-conversation-system-clear-at-2026-08-21"`

  - `"compact-2026-09-04"`

  - `"inline-tools-2026-09-15"`

  - `"mcp-client-2026-09-15"`

  - `"ce-plugins-2026-09-01"`

  - `"spend-limit-reads-2026-09-26"`

  - `"telemetry-destinations-2026-08-11"`

  - `"webhooks-2026-10-07"`

  - `"admin-user-sign-out-2026-10-08"`

  - `"message-threads-2026-08-12"`

  - `"analytics-usage-cost-2026-08-24"`

  - `"experimental-claude-tag-2026-10-21"`

  - `"admin-ip-allowlist-2026-10-22"`

  - `"ce-claude-code-managed-settings-2026-10-06"`

  - `"ce-connectors-2026-09-16"`

  - `"ce-project-tags-2026-10-09"`

  - `"efs-2026-10-01"`

  - `"google-managed-data-controls-2026-09-01"`

  - `"mcp-client-2026-11-21"`

  - `"platform-efs-attestation-2026-11-05"`

  - `"resumption-2026-10-08"`

  - `"thinking-display-titles-2026-12-01"`

  - `"user-profiles-billing-2026-10-01"`

- `"anthropic-workspace-id": optional string`

  Optional header to select the Workspace for this request. The value is a Workspace ID (for example, `wrkspc_011CZkZaBF1tNoB5wlCeusgy`).

  Only needed for credentials that can act on more than one Workspace. A credential that belongs to a specific Workspace may omit it; if sent, it must match that Workspace.

## Body parameters (form-data)

- `"files[]": array of file`

  Files to upload for the skill.

  All files must be in the same top-level directory and must include a SKILL.md file at the root of that directory.

## Returns

- `BetaSkillVersion object`

  - `type: "skill_version"`

    Object type.

    For Skill Versions, this is always `"skill_version"`.

    default: skill_version

  - `id: string`

    Unique identifier for this Skill Version. The id addresses the version in
    paths and pins it in references.

  - `created_at: string`

    ISO 8601 timestamp of when the skill was created.

    format: date-time

  - `description: string`

    Description of the skill version.

    This is extracted from the SKILL.md file in the skill upload.

  - `name: string`

    The Skill's immutable kebab-case slug, set at creation from the first
    upload's SKILL.md frontmatter `name` (or its enclosing directory). Every
    later upload must resolve to the same value. Also the top-level directory
    of the Skill's mounted files and the base name of a downloaded archive.

  - `skill_id: string`

    Unique identifier for the skill.

    The format and length of IDs may change over time.

## Errors

Any method can also return the general [HTTP errors](https://platform.claude.com/docs/en/api/errors?sdk=http).

Each code below is the value of `error.details.error_code` in the response body.

- `claude_code_key_creator_not_member` (HTTP status 400)

  The API key belongs to the Claude Code workspace, and the user who created it is no longer a member of the organization or of that workspace.

- `cmek_key_disabled` (HTTP status 400)

  The workspace's customer-managed encryption key is disabled or revoked. Re-enable the key, then retry.

- `cmek_key_network_blocked` (HTTP status 400)

  The key management service's network access controls blocked the request to the workspace's customer-managed encryption key. The key itself may be healthy.

- `organization_on_hold` (HTTP status 400)

  Anthropic has disabled the organization for trust and safety reasons. An organization disabled for any other reason, such as billing, does not get this code. `appeal_url`, when present, is where the organization can appeal.

- `storage_quota_exceeded` (HTTP status 400)

  The organization's file storage quota is exhausted. Delete files to free up space, then retry the upload.

- `cmek_context_unavailable` (HTTP status 503)

  The workspace's encryption settings could not be read, so the request was refused. Retry in a few minutes.

## Example

```bash
curl https://api.anthropic.com/v1/skills/$SKILL_ID/versions \
    -H 'Content-Type: multipart/form-data' \
    -H 'anthropic-version: 2026-10-21' \
    -H "Authorization: Bearer $ANTHROPIC_API_KEY" \
    -F 'files[]=@/path/to/file'
```

### Response (200)

```json
{
  "id": "id",
  "created_at": "2024-10-30T23:58:27.427722Z",
  "description": "description",
  "name": "name",
  "skill_id": "skill_01JAbcdefghijklmnopqrstuvw",
  "type": "skill_version"
}
```

## Example (Claude Platform on AWS)

```bash
curl https://aws-external-anthropic.$AWS_REGION.api.aws/v1/skills/$SKILL_ID/versions \
    -H 'Content-Type: multipart/form-data' \
    -H 'anthropic-version: 2026-10-21' \
    -H "Authorization: Bearer $ANTHROPIC_AWS_API_KEY" \
    -H "anthropic-workspace-id: $ANTHROPIC_AWS_WORKSPACE_ID" \
    -F 'files[]=@/path/to/file'
```

## Example (Google Cloud, Anthropic managed)

```bash
curl https://claude.googleapis.com/v1/projects/$ANTHROPIC_GOOGLE_CLOUD_PROJECT/locations/global/workspaces/$ANTHROPIC_GOOGLE_CLOUD_WORKSPACE_ID/invoke/v1/skills/$SKILL_ID/versions \
    -H 'Content-Type: multipart/form-data' \
    -H 'anthropic-version: 2026-10-21' \
    -H "Authorization: Bearer $(gcloud auth application-default print-access-token)" \
    -F 'files[]=@/path/to/file'
```

## Example (Microsoft Foundry)

```bash
curl https://$ANTHROPIC_FOUNDRY_RESOURCE.services.ai.azure.com/anthropic/v1/skills/$SKILL_ID/versions \
    -H 'Content-Type: multipart/form-data' \
    -H 'anthropic-version: 2026-10-21' \
    -H "api-key: $ANTHROPIC_FOUNDRY_API_KEY" \
    -F 'files[]=@/path/to/file'
```