---
title: Create Tunnel
url: https://platform.claude.com/docs/en/api/beta/tunnels/create
---

# Create Tunnel

**POST** `/v1/tunnels`

The Tunnels API is in research preview. It requires the `anthropic-beta: mcp-tunnels-2026-06-22` header and may change without a deprecation period. It supersedes the Admin API endpoints at `/v1/organizations/tunnels`, which remain available during a migration window.

Creates a tunnel. Creation allocates a fresh hostname and provisions the tunnel; it is not idempotent. The new tunnel rejects MCP traffic until at least one CA certificate is added.

## Headers

- `"anthropic-version": optional string`

  The version of the Claude API you want to use.

  Read more about versioning and our version history [here](https://platform.claude.com/docs/en/api/versioning?sdk=http).

- `"anthropic-beta": optional array of AnthropicBeta`

  This endpoint is in beta: requests must send `mcp-tunnels-2026-06-22` in this header.

  - `string`

  - `"computer-use-2024-10-22"`

  - `"computer-use-2025-01-24"`

  - `"output-128k-2025-02-19"`

  - `"mcp-client-2025-04-04"`

  - `"mcp-client-2025-11-20"`

  - `"dev-full-thinking-2025-05-14"`

  - `"interleaved-thinking-2025-05-14"`

  - `"code-execution-2025-05-22"`

  - `"context-1m-2025-08-07"`

  - `"context-management-2025-06-27"`

  - `"model-context-window-exceeded-2025-08-26"`

  - `"fast-mode-2026-02-01"`

  - `"output-300k-2026-03-24"`

  - `"user-profiles-2026-03-24"`

  - `"user-profiles-2026-08-18"`

  - `"user-profiles-2026-09-04"`

  - `"advisor-tool-2026-03-01"`

  - `"managed-agents-2026-04-01"`

  - `"dreaming-2026-04-21"`

  - `"thinking-token-count-2026-05-13"`

  - `"server-side-fallback-2026-06-01"`

  - `"server-side-fallback-2026-07-01"`

  - `"fallback-credit-2026-06-01"`

  - `"fallback-credit-2026-07-01"`

  - `"agent-memory-2026-07-22"`

  - `"mid-conversation-tool-changes-2026-07-01"`

  - `"compact-2026-01-12"`

  - `"computer-use-2025-11-24"`

  - `"mcp-tunnels-2026-06-22"`

  - `"structured-outputs-2025-11-13"`

  - `"task-budgets-2026-03-13"`

  - `"thinking-display-updates-2026-08-18"`

  - `"mid-conversation-output-config-2026-07-01"`

  - `"thinking-binding-controls-2026-08-01"`

  - `"mid-conversation-system-clear-at-2026-08-21"`

  - `"compact-2026-09-04"`

  - `"inline-tools-2026-09-15"`

  - `"mcp-client-2026-09-15"`

  - `"ce-plugins-2026-09-01"`

  - `"spend-limit-reads-2026-09-26"`

  - `"telemetry-destinations-2026-08-11"`

  - `"webhooks-2026-10-07"`

  - `"admin-user-sign-out-2026-10-08"`

  - `"message-threads-2026-08-12"`

  - `"analytics-usage-cost-2026-08-24"`

  - `"experimental-claude-tag-2026-10-21"`

  - `"admin-ip-allowlist-2026-10-22"`

  - `"ce-claude-code-managed-settings-2026-10-06"`

  - `"ce-connectors-2026-09-16"`

  - `"ce-project-tags-2026-10-09"`

  - `"efs-2026-10-01"`

  - `"google-managed-data-controls-2026-09-01"`

  - `"mcp-client-2026-11-21"`

  - `"platform-efs-attestation-2026-11-05"`

  - `"resumption-2026-10-08"`

  - `"thinking-display-titles-2026-12-01"`

  - `"user-profiles-billing-2026-10-01"`

- `"anthropic-workspace-id": optional string`

  Optional header to select the Workspace for this request. The value is a Workspace ID (for example, `wrkspc_011CZkZaBF1tNoB5wlCeusgy`).

  Only needed for credentials that can act on more than one Workspace. A credential that belongs to a specific Workspace may omit it; if sent, it must match that Workspace.

## Body parameters

- `display_name: optional string or null`

  Optional human-readable name for the tunnel (1-255 characters).

  minLength: 1, maxLength: 255

## Returns

- `BetaTunnel object`

  An MCP tunnel.

  - `type: "tunnel"`

  - `id: string`

    Unique identifier for the tunnel, prefixed with `tnl_`.

  - `archived_at: string or null`

    RFC 3339 datetime string indicating when the tunnel was archived. Null if it is not archived.

    format: date-time

  - `created_at: string`

    RFC 3339 datetime string indicating when the tunnel was created.

    format: date-time

  - `display_name: string or null`

    Human-readable name for the tunnel (1-255 characters). Null if unset or withheld.

  - `domain: string`

    Anthropic-assigned hostname for the tunnel. MCP server URLs whose host is a subdomain of this value are routed through the tunnel. Globally unique and never reused, even after the tunnel is archived.

## Example

```bash
curl https://api.anthropic.com/v1/tunnels \
    -H 'Content-Type: application/json' \
    -H 'anthropic-version: 2026-10-21' \
    -H 'anthropic-beta: mcp-tunnels-2026-06-22' \
    -H "Authorization: Bearer $ANTHROPIC_API_KEY" \
    -d '{
          "display_name": "Internal MCP servers"
        }'
```

### Response (200)

```json
{
  "id": "id",
  "archived_at": "2019-12-27T18:11:19.117Z",
  "created_at": "2019-12-27T18:11:19.117Z",
  "display_name": "display_name",
  "domain": "domain",
  "type": "tunnel"
}
```