---
title: Create Tunnel Certificate
url: https://platform.claude.com/docs/en/api/beta/tunnels/certificates/create
---

# Create Tunnel Certificate

**POST** `/v1/tunnels/{tunnel_id}/certificates`

The Tunnels API is in research preview. It requires the `anthropic-beta: mcp-tunnels-2026-06-22` header and may change without a deprecation period. It supersedes the Admin API endpoints at `/v1/organizations/tunnels`, which remain available during a migration window.

Registers a public CA certificate on a tunnel. Anthropic verifies the gateway's server certificate against this CA when it terminates the inner TLS session. A tunnel holds at most two non-archived certificates.

## Path parameters

- `tunnel_id: string`

  ID of the tunnel (`tnl_...`).

## Headers

- `"anthropic-version": optional string`

  The version of the Claude API you want to use.

  Read more about versioning and our version history [here](https://platform.claude.com/docs/en/api/versioning?sdk=http).

- `"anthropic-beta": optional array of AnthropicBeta`

  This endpoint is in beta: requests must send `mcp-tunnels-2026-06-22` in this header.

  - `string`

  - `"computer-use-2024-10-22"`

  - `"computer-use-2025-01-24"`

  - `"output-128k-2025-02-19"`

  - `"mcp-client-2025-04-04"`

  - `"mcp-client-2025-11-20"`

  - `"dev-full-thinking-2025-05-14"`

  - `"interleaved-thinking-2025-05-14"`

  - `"code-execution-2025-05-22"`

  - `"context-1m-2025-08-07"`

  - `"context-management-2025-06-27"`

  - `"model-context-window-exceeded-2025-08-26"`

  - `"fast-mode-2026-02-01"`

  - `"output-300k-2026-03-24"`

  - `"user-profiles-2026-03-24"`

  - `"user-profiles-2026-08-18"`

  - `"user-profiles-2026-09-04"`

  - `"advisor-tool-2026-03-01"`

  - `"managed-agents-2026-04-01"`

  - `"dreaming-2026-04-21"`

  - `"thinking-token-count-2026-05-13"`

  - `"server-side-fallback-2026-06-01"`

  - `"server-side-fallback-2026-07-01"`

  - `"fallback-credit-2026-06-01"`

  - `"fallback-credit-2026-07-01"`

  - `"agent-memory-2026-07-22"`

  - `"mid-conversation-tool-changes-2026-07-01"`

  - `"compact-2026-01-12"`

  - `"computer-use-2025-11-24"`

  - `"mcp-tunnels-2026-06-22"`

  - `"structured-outputs-2025-11-13"`

  - `"task-budgets-2026-03-13"`

  - `"thinking-display-updates-2026-08-18"`

  - `"mid-conversation-output-config-2026-07-01"`

  - `"thinking-binding-controls-2026-08-01"`

  - `"mid-conversation-system-clear-at-2026-08-21"`

  - `"compact-2026-09-04"`

  - `"inline-tools-2026-09-15"`

  - `"mcp-client-2026-09-15"`

  - `"ce-plugins-2026-09-01"`

  - `"spend-limit-reads-2026-09-26"`

  - `"telemetry-destinations-2026-08-11"`

  - `"webhooks-2026-10-07"`

  - `"admin-user-sign-out-2026-10-08"`

  - `"message-threads-2026-08-12"`

  - `"analytics-usage-cost-2026-08-24"`

  - `"experimental-claude-tag-2026-10-21"`

  - `"admin-ip-allowlist-2026-10-22"`

  - `"ce-claude-code-managed-settings-2026-10-06"`

  - `"ce-connectors-2026-09-16"`

  - `"ce-project-tags-2026-10-09"`

  - `"efs-2026-10-01"`

  - `"google-managed-data-controls-2026-09-01"`

  - `"mcp-client-2026-11-21"`

  - `"platform-efs-attestation-2026-11-05"`

  - `"resumption-2026-10-08"`

  - `"thinking-display-titles-2026-12-01"`

  - `"user-profiles-billing-2026-10-01"`

- `"anthropic-workspace-id": optional string`

  Optional header to select the Workspace for this request. The value is a Workspace ID (for example, `wrkspc_011CZkZaBF1tNoB5wlCeusgy`).

  Only needed for credentials that can act on more than one Workspace. A credential that belongs to a specific Workspace may omit it; if sent, it must match that Workspace.

## Body parameters

- `ca_certificate_pem: string`

  PEM-encoded X.509 CA certificate. Must contain exactly one certificate and no private-key material. Maximum 8KB.

  maxLength: 8192

## Returns

- `BetaTunnelCertificate object`

  A CA certificate attached to a tunnel.

  - `type: "tunnel_certificate"`

  - `id: string`

    Unique identifier for the certificate, prefixed with `tcrt_`.

  - `archived_at: string or null`

    RFC 3339 datetime string indicating when the certificate was archived. Null if it is still in the trusted set.

    format: date-time

  - `created_at: string`

    RFC 3339 datetime string indicating when the certificate was registered.

    format: date-time

  - `expires_at: string or null`

    RFC 3339 datetime string indicating when the certificate expires, or `null` if it does not expire.

    format: date-time

  - `fingerprint: string`

    Lowercase hex SHA-256 fingerprint of the certificate's DER encoding.

  - `tunnel_id: string`

    ID of the tunnel the certificate is registered against.

## Example

```bash
curl https://api.anthropic.com/v1/tunnels/$TUNNEL_ID/certificates \
    -H 'Content-Type: application/json' \
    -H 'anthropic-version: 2026-10-21' \
    -H 'anthropic-beta: mcp-tunnels-2026-06-22' \
    -H "Authorization: Bearer $ANTHROPIC_API_KEY" \
    -d '{
          "ca_certificate_pem": "ca_certificate_pem"
        }'
```

### Response (200)

```json
{
  "id": "id",
  "archived_at": "2019-12-27T18:11:19.117Z",
  "created_at": "2019-12-27T18:11:19.117Z",
  "expires_at": "2019-12-27T18:11:19.117Z",
  "fingerprint": "fingerprint",
  "tunnel_id": "tunnel_id",
  "type": "tunnel_certificate"
}
```