---
title: Create Tunnel Certificate
url: https://platform.claude.com/docs/en/api/beta/organization/mcp_tunnels/tunnel_certificates/create
---

# Create Tunnel Certificate

**POST** `/v1/organizations/tunnels/{tunnel_id}/certificates`

**Deprecated**

**Deprecated.** This Admin API endpoint is superseded by `/v1/tunnels` on the Claude API and will be removed after a migration window. New integrations should use [`/v1/tunnels`](https://platform.claude.com/docs/en/api/beta/tunnels?sdk=http) with the `anthropic-beta: mcp-tunnels-2026-06-22` header and a WIF token carrying the `workspace:manage_tunnels` scope. Existing integrations continue to work with the `mcp-tunnels-2026-05-19` header and `org:manage_tunnels` scope during the migration window.

Register a public CA certificate for the tunnel.

Anthropic verifies the gateway's server certificate against this CA
when it terminates the inner TLS session. The PEM body must contain
exactly one X.509 certificate and no private-key material. A tunnel
holds at most two non-archived certificates.

## Path parameters

- `tunnel_id: string`

  ID of the Tunnel.

## Headers

- `"anthropic-version": optional string`

  The version of the Claude API you want to use.

  Read more about versioning and our version history [here](https://platform.claude.com/docs/en/api/versioning?sdk=http).

- `"anthropic-beta": array of AnthropicBeta`

  This endpoint is in beta: requests must send `mcp-tunnels-2026-05-19` in this header.

  - `string`

  - `"computer-use-2024-10-22"`

  - `"computer-use-2025-01-24"`

  - `"output-128k-2025-02-19"`

  - `"mcp-client-2025-04-04"`

  - `"mcp-client-2025-11-20"`

  - `"dev-full-thinking-2025-05-14"`

  - `"interleaved-thinking-2025-05-14"`

  - `"code-execution-2025-05-22"`

  - `"context-1m-2025-08-07"`

  - `"context-management-2025-06-27"`

  - `"model-context-window-exceeded-2025-08-26"`

  - `"fast-mode-2026-02-01"`

  - `"output-300k-2026-03-24"`

  - `"user-profiles-2026-03-24"`

  - `"user-profiles-2026-08-18"`

  - `"user-profiles-2026-09-04"`

  - `"advisor-tool-2026-03-01"`

  - `"managed-agents-2026-04-01"`

  - `"dreaming-2026-04-21"`

  - `"thinking-token-count-2026-05-13"`

  - `"server-side-fallback-2026-06-01"`

  - `"server-side-fallback-2026-07-01"`

  - `"fallback-credit-2026-06-01"`

  - `"fallback-credit-2026-07-01"`

  - `"agent-memory-2026-07-22"`

  - `"mid-conversation-tool-changes-2026-07-01"`

  - `"compact-2026-01-12"`

  - `"computer-use-2025-11-24"`

  - `"mcp-tunnels-2026-06-22"`

  - `"structured-outputs-2025-11-13"`

  - `"task-budgets-2026-03-13"`

  - `"thinking-display-updates-2026-08-18"`

  - `"mid-conversation-output-config-2026-07-01"`

  - `"thinking-binding-controls-2026-08-01"`

  - `"mid-conversation-system-clear-at-2026-08-21"`

  - `"compact-2026-09-04"`

  - `"inline-tools-2026-09-15"`

  - `"mcp-client-2026-09-15"`

  - `"ce-plugins-2026-09-01"`

  - `"spend-limit-reads-2026-09-26"`

  - `"telemetry-destinations-2026-08-11"`

  - `"webhooks-2026-10-07"`

  - `"admin-user-sign-out-2026-10-08"`

  - `"message-threads-2026-08-12"`

  - `"analytics-usage-cost-2026-08-24"`

  - `"experimental-claude-tag-2026-10-21"`

  - `"admin-ip-allowlist-2026-10-22"`

  - `"ce-claude-code-managed-settings-2026-10-06"`

  - `"ce-connectors-2026-09-16"`

  - `"ce-project-tags-2026-10-09"`

  - `"efs-2026-10-01"`

  - `"google-managed-data-controls-2026-09-01"`

  - `"mcp-client-2026-11-21"`

  - `"platform-efs-attestation-2026-11-05"`

  - `"resumption-2026-10-08"`

  - `"thinking-display-titles-2026-12-01"`

  - `"user-profiles-billing-2026-10-01"`

## Body parameters

- `ca_certificate_pem: string`

  PEM-encoded X.509 CA certificate. Must contain exactly one certificate and
  no private-key material.

  maxLength: 8192

## Returns

- `BetaOrganizationTunnelCertificate object`

  - `type: "tunnel_certificate"`

    Object type. Always `tunnel_certificate` for Tunnel Certificates.

    default: tunnel_certificate

  - `id: string`

    ID of the Tunnel Certificate.

  - `archived_at: string or null`

    RFC 3339 datetime string indicating when the certificate was archived, or
    `null` if it is not archived.

    format: date-time

  - `created_at: string`

    RFC 3339 datetime string indicating when the certificate was registered.

    format: date-time

  - `expires_at: string or null`

    RFC 3339 datetime string indicating when the certificate expires, or
    `null` if it does not expire.

    format: date-time

  - `fingerprint: string`

    The certificate's SHA-256 fingerprint, as a lowercase hex string.

  - `tunnel_id: string`

    ID of the Tunnel this certificate is registered against.

## Errors

Any method can also return the general [HTTP errors](https://platform.claude.com/docs/en/api/errors?sdk=http).

Each code below is the value of `error.details.error_code` in the response body.

- `sandbox_egress_restricted` (HTTP status 403)

  The request came from a Claude sandbox with restricted network access, which is not allowed to make this request. Send it from outside the sandbox, or from a sandbox with unrestricted network access.

## Example

```bash
curl https://api.anthropic.com/v1/organizations/tunnels/$TUNNEL_ID/certificates \
    -H 'Content-Type: application/json' \
    -H 'anthropic-version: 2026-10-21' \
    -H 'anthropic-beta: mcp-tunnels-2026-05-19' \
    -H "Authorization: Bearer $ANTHROPIC_API_KEY" \
    -d '{
          "ca_certificate_pem": "-----BEGIN CERTIFICATE-----\nMIIBexampleEXAMPLEexampleEXAMPLEexampleEXAMPLEexampleEXAMPLEexa\n...illustrative placeholder, not a real certificate...\n-----END CERTIFICATE-----\n"
        }'
```

### Response (200)

```json
{
  "id": "tcrt_01JmWq4ZxnBvR7tKpY2sLdH9",
  "archived_at": "2024-11-01T23:59:27.427722Z",
  "created_at": "2024-10-30T23:58:27.427722Z",
  "expires_at": "2024-10-30T23:58:27.427722Z",
  "fingerprint": "9f86d081884c7d659a2feaa0c55ad015a3bf4f1b2b0b822cd15d6c15b0f00a08",
  "tunnel_id": "tnl_01Hx9Kp2RtQvMn3sWbYdLcF8",
  "type": "tunnel_certificate"
}
```