---
title: Create User Profile
url: https://platform.claude.com/docs/en/api/beta/user_profiles/create
---

# Create User Profile

**POST** `/v1/user_profiles`

Register one of your end customers and get the ID to send on the requests you make for them.

See the [User profiles guide](https://platform.claude.com/docs/en/manage-claude/user-profiles?sdk=http#create-a-profile-for-each-end-customer) for what to send.

## Headers

- `"anthropic-version": optional string`

  The version of the Claude API you want to use.

  Read more about versioning and our version history [here](https://platform.claude.com/docs/en/api/versioning?sdk=http).

- `"anthropic-beta": optional array of AnthropicBeta`

  Optional header to specify the beta version(s) you want to use.

  - `string`

  - `"computer-use-2024-10-22"`

  - `"computer-use-2025-01-24"`

  - `"output-128k-2025-02-19"`

  - `"mcp-client-2025-04-04"`

  - `"mcp-client-2025-11-20"`

  - `"dev-full-thinking-2025-05-14"`

  - `"interleaved-thinking-2025-05-14"`

  - `"code-execution-2025-05-22"`

  - `"context-1m-2025-08-07"`

  - `"context-management-2025-06-27"`

  - `"model-context-window-exceeded-2025-08-26"`

  - `"fast-mode-2026-02-01"`

  - `"output-300k-2026-03-24"`

  - `"user-profiles-2026-03-24"`

  - `"user-profiles-2026-08-18"`

  - `"user-profiles-2026-09-04"`

  - `"advisor-tool-2026-03-01"`

  - `"managed-agents-2026-04-01"`

  - `"dreaming-2026-04-21"`

  - `"thinking-token-count-2026-05-13"`

  - `"server-side-fallback-2026-06-01"`

  - `"server-side-fallback-2026-07-01"`

  - `"fallback-credit-2026-06-01"`

  - `"fallback-credit-2026-07-01"`

  - `"agent-memory-2026-07-22"`

  - `"mid-conversation-tool-changes-2026-07-01"`

  - `"compact-2026-01-12"`

  - `"computer-use-2025-11-24"`

  - `"mcp-tunnels-2026-06-22"`

  - `"structured-outputs-2025-11-13"`

  - `"task-budgets-2026-03-13"`

  - `"thinking-display-updates-2026-08-18"`

  - `"mid-conversation-output-config-2026-07-01"`

  - `"thinking-binding-controls-2026-08-01"`

  - `"mid-conversation-system-clear-at-2026-08-21"`

  - `"compact-2026-09-04"`

  - `"inline-tools-2026-09-15"`

  - `"mcp-client-2026-09-15"`

  - `"ce-plugins-2026-09-01"`

  - `"spend-limit-reads-2026-09-26"`

  - `"telemetry-destinations-2026-08-11"`

  - `"webhooks-2026-10-07"`

  - `"admin-user-sign-out-2026-10-08"`

  - `"message-threads-2026-08-12"`

  - `"analytics-usage-cost-2026-08-24"`

  - `"experimental-claude-tag-2026-10-21"`

  - `"admin-ip-allowlist-2026-10-22"`

  - `"ce-claude-code-managed-settings-2026-10-06"`

  - `"ce-connectors-2026-09-16"`

  - `"ce-project-tags-2026-10-09"`

  - `"efs-2026-10-01"`

  - `"google-managed-data-controls-2026-09-01"`

  - `"mcp-client-2026-11-21"`

  - `"platform-efs-attestation-2026-11-05"`

  - `"resumption-2026-10-08"`

  - `"thinking-display-titles-2026-12-01"`

  - `"user-profiles-billing-2026-10-01"`

- `"anthropic-workspace-id": optional string`

  Optional header to select the Workspace for this request. The value is a Workspace ID (for example, `wrkspc_011CZkZaBF1tNoB5wlCeusgy`).

  Only needed for credentials that can act on more than one Workspace. A credential that belongs to a specific Workspace may omit it; if sent, it must match that Workspace.

## Body parameters

- `access_type: optional "application" or "passthrough"`

  How the platform uses the API for this entity. `application` (default): the profile represents an individual end-user of the platform's product. `passthrough`: the profile identifies a company the platform resells Claude access to.

  - `"application"`

    The user profile represents an individual end-user of a product that the platform builds on the API. New profiles get this value by default.

  - `"passthrough"`

    The user profile represents a company that the platform resells Claude access to.

- `external_user_details: optional BetaUserProfileExternalUserDetailsParams`

  Details about the entity this profile represents, as the platform states them. Every field is optional. Not accepted under the legacy `user-profiles-2026-03-24` and `user-profiles-2026-08-18` beta headers, which take the top-level `external_id` (and, under `user-profiles-2026-08-18`, `external_user_onboarded_at`) instead.

  - `account_status: optional "active" or "suspended" or "blocked" or null`

    The status of the entity's account on the platform: `active`, `suspended` or `blocked`.

    - `"active"`

      The platform has neither restricted nor barred the account of the entity that the user profile represents.

    - `"suspended"`

      The platform has restricted the account of the entity that the user profile represents and may restore it.

    - `"blocked"`

      The platform has barred the account of the entity that the user profile represents.

  - `country: optional string or null`

    The country of the entity (not of the platform), as the platform determines it: an ISO 3166-1 alpha-2 code in upper case, for example `US`. Only the form, two uppercase ASCII letters, is checked.

    pattern: ^[A-Z]{2}$

  - `email_hash: optional string or null`

    A hash of the entity's email address, computed by the platform. Anthropic treats it as an opaque string and does not prescribe the hash function. 1 to 255 characters.

    minLength: 1, maxLength: 255

  - `entity_type: optional "individual" or "business" or "non_profit" or "government" or null`

    What kind of entity the profile represents: `individual`, `business`, `non_profit` or `government`.

    - `"individual"`

    - `"business"`

    - `"non_profit"`

    - `"government"`

  - `name_hash: optional string or null`

    A hash of the entity's name, computed by the platform. Anthropic treats it as an opaque string and does not prescribe the hash function. 1 to 255 characters.

    minLength: 1, maxLength: 255

  - `onboarded_at: optional string`

    When the entity opened its account with the platform, in RFC 3339 format: for an `application` profile, when the end-user signed up; for a `passthrough` profile, when the company became the platform's customer. Must be a complete timestamp no more than 1 minute in the future.

    format: date-time

  - `reference_id: optional string or null`

    The platform's own reference for the entity, for example the key of the end-user's row in the platform's database. Not interpreted by Anthropic and not enforced unique. 1 to 255 characters.

    minLength: 1, maxLength: 255

- `metadata: optional map[string]`

  Free-form key-value data to attach to this user profile. Maximum 16 keys, with keys up to 64 characters and values up to 512 characters. Values must be non-empty strings.

- `name: optional string or null`

  Optional for all profiles. Real-world name of the entity this profile represents (company or individual); for a company the platform resells Claude access to (`access_type` `passthrough`), that company's name where known. Maximum 255 characters.

  minLength: 1, maxLength: 255

- `policy_attestations: optional map[BetaUserProfilePolicyAttestationParams]`

  Policy attestations to record on the new profile, keyed by attestation key (for example `efs_edc_20261119`). Each value says how the platform established the attestation. A key sent with `null` records nothing. Keys must be attestation keys that Anthropic has published; any other key is rejected. Needs the `platform-efs-attestation-2026-11-05` beta header, and only platforms that Anthropic has approved for this can send it.

  - `BetaUserProfilePolicyAttestationListMatch object`

    The platform found the end customer in a version of the attestation key's eligibility list.

    - `type: "list"`

    - `eligibility_list_id: string`

      ID of the version of the attestation key's eligibility list in which the platform found the end customer, prefixed `elst_`.

  - `BetaUserProfilePolicyAttestationDefinition object`

    The platform itself applied the definition in the attestation key's policy. Only platforms that Anthropic has approved to apply the definition themselves may use this type. Others use `list`.

    - `type: "policy"`

## Returns

- `BetaUserProfile object`

  A record of an entity that the platform serves through the API, such as an end-user of the platform's product or a company that the platform resells Claude access to.

  A Messages, Message Batches or token counting request can send a profile's `id` in the `anthropic-user-profile-id` header to attribute the request to that entity.

  - `type: "user_profile"`

    Object type. Always `user_profile`.

  - `id: string`

    Unique identifier for this user profile, prefixed `uprof_`.

  - `access_type: "application" or "passthrough"`

    How the platform uses the API for this entity: `application` (default) or `passthrough`. Absent under the legacy `user-profiles-2026-03-24` beta header.

    - `"application"`

      The user profile represents an individual end-user of a product that the platform builds on the API. New profiles get this value by default.

    - `"passthrough"`

      The user profile represents a company that the platform resells Claude access to.

  - `created_at: string`

    When this user profile was created, in RFC 3339 format.

    format: date-time

  - `enforcement_actions: array of BetaUserProfileEnforcementAction`

    The enforcement actions open on this profile; empty when none is open. Absent under the `user-profiles-2026-09-04` and earlier beta headers.

    - `BetaUserProfileEnforcementActionRestriction object`

      Anthropic has limited how it serves the end user until the action is resolved. The end user may still be served in part.

      - `type: "restriction"`

      - `id: string`

        The action's ID (`enac_...`), stable while the action is open.

      - `action: BetaUserProfileEnforcementActionNextStep or null`

        The next step on the action: `verify` or `null`. `verify`: the end user can clear it now by passing an identity check. `null`: there is nothing the end user can do now to clear it, including while Anthropic reviews an identity check the end user submitted.

      - `expires_at: string or null`

        When the action ends on its own, in RFC 3339 format; it stops showing once this time has passed. `null` when it has no end date, and always `null` when `reason` is `account_compromise`.

        format: date-time

      - `opened_at: string`

        When Anthropic opened the action, in RFC 3339 format.

        format: date-time

      - `reason: BetaUserProfileEnforcementActionReason`

        Why Anthropic placed the limit: `unsupported_region`, `fraud_or_abuse`, `high_harm`, `usage_policy_violation`, `account_compromise` or `unspecified`.

        - `"unsupported_region"`

        - `"fraud_or_abuse"`

        - `"high_harm"`

        - `"usage_policy_violation"`

        - `"account_compromise"`

        - `"unspecified"`

    - `BetaUserProfileEnforcementActionBan object`

      Anthropic has stopped serving the end user where the ban applies and does not plan to serve them there again.

      - `type: "ban"`

      - `id: string`

        The action's ID (`enac_...`), stable while the action is open.

      - `action: BetaUserProfileEnforcementActionNextStep or null`

        Always `null`: the end user cannot clear a ban.

      - `expires_at: string or null`

        Always `null`: a ban has no end date.

        format: date-time

      - `opened_at: string`

        When Anthropic opened the action, in RFC 3339 format.

        format: date-time

      - `reason: BetaUserProfileEnforcementActionReason`

        Why Anthropic placed the limit: `unsupported_region`, `fraud_or_abuse`, `high_harm`, `usage_policy_violation`, `account_compromise` or `unspecified`.

  - `enforcement_status: BetaUserProfileEnforcementStatus`

    Anthropic's enforcement status of this profile, from its open enforcement actions and any identity check under review, by the first rule that applies: `banned` while any open action is a `ban`; `pending` while a restriction that an identity check can clear is open, the end user has submitted that check, Anthropic's review of it has not ended, and no open action's `reason` is `account_compromise`; `restricted` while any action is open; `unrestricted` while none is. Absent under the `user-profiles-2026-09-04` and earlier beta headers.

    - `"unrestricted"`

    - `"pending"`

    - `"restricted"`

    - `"banned"`

  - `external_user_details: BetaUserProfileExternalUserDetails`

    Details about the entity this profile represents, as the platform states them; not verified by Anthropic. Every field is present, `null` until the platform supplies a value. Absent under the legacy `user-profiles-2026-03-24` and `user-profiles-2026-08-18` beta headers, which serve `reference_id` as the top-level `external_id` and, under `user-profiles-2026-08-18`, `onboarded_at` as `external_user_onboarded_at`.

    - `account_status: "active" or "suspended" or "blocked" or null`

      The status of the entity's account on the platform: `active`, `suspended` or `blocked`. `null` until the platform supplies one.

      - `"active"`

        The platform has neither restricted nor barred the account of the entity that the user profile represents.

      - `"suspended"`

        The platform has restricted the account of the entity that the user profile represents and may restore it.

      - `"blocked"`

        The platform has barred the account of the entity that the user profile represents.

    - `country: string or null`

      The country the platform associates with the entity, as an ISO 3166-1 alpha-2 code. `null` until the platform supplies one.

    - `email_hash: string or null`

      The platform-computed hash of the entity's email address. `null` until the platform supplies one.

    - `entity_type: "individual" or "business" or "non_profit" or "government" or null`

      What kind of entity the profile represents: `individual`, `business`, `non_profit` or `government`. `null` until the platform supplies one.

      - `"individual"`

      - `"business"`

      - `"non_profit"`

      - `"government"`

    - `name_hash: string or null`

      The platform-computed hash of the entity's name. `null` until the platform supplies one.

    - `onboarded_at: string or null`

      When the entity opened its account with the platform, as stated by the platform, in RFC 3339 format (UTC). `null` until the platform supplies one.

      format: date-time

    - `reference_id: string or null`

      The platform's own reference for the entity. `null` until the platform supplies one.

  - `metadata: map[string]`

    Arbitrary key-value metadata. Maximum 16 pairs, keys up to 64 chars, values up to 512 chars.

  - `name: string or null`

    Real-world name of the entity this profile represents (company or individual). For a company the platform resells Claude access to (`access_type` `passthrough`) this is that company's name. `null` until the platform supplies one.

  - `policy_attestations: map[BetaUserProfilePolicyAttestation]`

    Policy attestations recorded on this profile, keyed by attestation key (for example `efs_edc_20261119`). Each value says how the platform established the attestation. Send the `platform-efs-attestation-2026-11-05` beta header to read these; without that header this can be `{}` whatever the profile holds.

    - `BetaUserProfilePolicyAttestationListMatch object`

      The platform found the end customer in a version of the attestation key's eligibility list.

      - `type: "list"`

      - `eligibility_list_id: string`

        ID of the version of the attestation key's eligibility list in which the platform found the end customer, prefixed `elst_`.

    - `BetaUserProfilePolicyAttestationDefinition object`

      The platform itself applied the definition in the attestation key's policy. Only platforms that Anthropic has approved to apply the definition themselves may use this type. Others use `list`.

      - `type: "policy"`

    - `BetaUserProfilePolicyAttestationUnspecified object`

      The attestation was recorded without saying how it was established.

      - `type: "unspecified"`

  - `programs: BetaUserProfilePrograms`

    The profile's standing in each Anthropic program, such as the Cyber Verification Program. Present when the request sends no user-profiles beta header; absent under the `user-profiles-2026-09-04` and earlier beta headers, which serve `trust_grants` instead.

    - `cyber: BetaUserProfileCyberProgram or null`

      The profile's standing in the Cyber Verification Program. `null` when the profile has no status in it. Only retrieving the profile gives the full answer: a list or update response can show `null`, or a status other than `active`, for a profile that reads `active` when retrieved.

      - `requirements: BetaUserProfileCyberRequirements or null`

        What a request that names the profile must allow to get the relaxed safeguards of every `active` tier. `null` when no tier is `active`, and wherever `tiers` is `{}`.

        - `data_retention: boolean`

          Whether Anthropic must be able to retain the request's inference data.

        - `human_review: boolean`

          Whether Anthropic personnel must be allowed to review the data retained from the request.

      - `status: BetaUserProfileProgramStatus`

        `active` when at least one tier is `active`, or when the profile has the program's access to earlier models. That access is not a tier: a profile that has it alone reads `active` with every tier `inactive`, or with `tiers` `{}` on a response that does not report tiers. When nothing is `active`, `pending` means that an application or enrollment is under review, or that what Anthropic approved does not yet apply to this profile, and `rejected` means that the application or enrollment was declined.

        - `"active"`

          The profile is in the program.

        - `"pending"`

          The profile is not in the program yet, and something is still awaited.

        - `"rejected"`

          The profile is not in the program and nothing is awaited: Anthropic has declined, or has withdrawn an earlier approval.

      - `tiers: map[BetaUserProfileCyberTier]`

        The program's tiers, keyed by tier: `a` (Specialized Access), `b` (Red Team Access) and `c` (Defense Access). A response reports either every tier or none. When it reports them, as retrieving the profile normally does, every tier has a key, whether or not it applies to the profile. When it does not, as in the list of user profiles, `tiers` is `{}`, which does not mean that the tiers are inactive. No tier implies another, so read the tier you need. Anthropic may add tiers; ignore a key you do not recognize.

        - `status: "active" or "inactive"`

          `active` when the tier applies to the profile, otherwise `inactive`. The response does not say why a tier is `inactive`: it can be in review, declined, withdrawn, never applied for, or approved but not applied to this profile.

          - `"active"`

          - `"inactive"`

    - `efs: BetaUserProfileEfsProgram or null`

      The profile's standing in Enterprise Frontier Safeguards. `null` unless the platform's attestation for the program is in place on this profile, or the entity it represents has applied to the program. A list of user profiles does not report this program: there it reads `null` for every profile, so retrieve the profile to read it.

      - `features: map[BetaUserProfileEfsFeature]`

        The program's features, keyed by feature: `data_retention_exemption` (use of models that normally require data retention, without the data being retained), `cmek` (customer-managed encryption keys) and `storage` (customer-owned storage). Every feature that the caller's organization may read has a key, whether or not it is approved; a missing key does not mean that the feature is inactive. Anthropic may add features; ignore a key you do not recognize.

        - `status: "active" or "inactive"`

          `active` when Anthropic has approved the entity the profile represents to use the feature, otherwise `inactive`. `active` does not mean that the feature is set up or switched on, which is a separate step.

          - `"active"`

          - `"inactive"`

      - `status: BetaUserProfileProgramStatus`

        Anthropic's decision on the entity the profile represents: `pending` while it is awaited, `active` once Anthropic has approved the entity for the program, or `rejected` once Anthropic has declined or has removed the entity from the program. `active` does not mean that any one feature is approved: read the feature you need in `features`.

  - `updated_at: string`

    When this user profile was last modified, in RFC 3339 format. It normally also updates shortly after Anthropic gives the profile an approval or withdraws one. Other changes to the statuses that Anthropic reports do not always update it, so read the status itself rather than watching this timestamp.

    format: date-time

## Example

```bash
curl https://api.anthropic.com/v1/user_profiles \
    -H 'Content-Type: application/json' \
    -H 'anthropic-version: 2026-10-21' \
    -H "Authorization: Bearer $ANTHROPIC_API_KEY" \
    -d '{
          "external_user_details": {
            "account_status": "active",
            "country": "US",
            "entity_type": "business",
            "onboarded_at": "2024-11-02T08:15:00Z",
            "reference_id": "user_12345"
          },
          "metadata": {},
          "name": "Example User"
        }'
```

### Response (200)

```json
{
  "id": "uprof_011CZkZCu8hGbp5mYRQgUmz9",
  "access_type": "application",
  "created_at": "2026-03-15T10:00:00Z",
  "enforcement_actions": [],
  "enforcement_status": "unrestricted",
  "external_user_details": {
    "account_status": "active",
    "country": "US",
    "email_hash": null,
    "entity_type": "business",
    "name_hash": null,
    "onboarded_at": "2024-11-02T08:15:00Z",
    "reference_id": "user_12345"
  },
  "metadata": {},
  "name": "Example User",
  "policy_attestations": {},
  "programs": {
    "cyber": {
      "requirements": null,
      "status": "active",
      "tiers": {
        "a": {
          "status": "inactive"
        },
        "b": {
          "status": "inactive"
        },
        "c": {
          "status": "inactive"
        }
      }
    },
    "efs": null
  },
  "type": "user_profile",
  "updated_at": "2026-03-15T10:00:00Z"
}
```

## Example (Claude Platform on AWS)

```bash
curl https://aws-external-anthropic.$AWS_REGION.api.aws/v1/user_profiles \
    -H 'Content-Type: application/json' \
    -H 'anthropic-version: 2026-10-21' \
    --aws-sigv4 "aws:amz:$AWS_REGION:aws-external-anthropic" \
    --user "$AWS_ACCESS_KEY_ID:$AWS_SECRET_ACCESS_KEY" \
    -H "x-amz-security-token: $AWS_SESSION_TOKEN" \
    -H "anthropic-workspace-id: $ANTHROPIC_AWS_WORKSPACE_ID" \
    -d '{
          "external_user_details": {
            "account_status": "active",
            "country": "US",
            "entity_type": "business",
            "onboarded_at": "2024-11-02T08:15:00Z",
            "reference_id": "user_12345"
          },
          "metadata": {},
          "name": "Example User"
        }'
```

## Example (Google Cloud, Anthropic managed)

```bash
curl https://claude.googleapis.com/v1/projects/$ANTHROPIC_GOOGLE_CLOUD_PROJECT/locations/global/claudeOrganization/invoke/v1/user_profiles \
    -H 'Content-Type: application/json' \
    -H 'anthropic-version: 2026-10-21' \
    -H "Authorization: Bearer $(gcloud auth application-default print-access-token)" \
    -d '{
          "external_user_details": {
            "account_status": "active",
            "country": "US",
            "entity_type": "business",
            "onboarded_at": "2024-11-02T08:15:00Z",
            "reference_id": "user_12345"
          },
          "metadata": {},
          "name": "Example User"
        }'
```