---
title: Create Workspace
url: https://platform.claude.com/docs/en/api/beta/organization/workspaces/create
---

# Create Workspace

**POST** `/v1/organizations/workspaces`

Create Workspace

## Headers

- `"anthropic-version": optional string`

  The version of the Claude API you want to use.

  Read more about versioning and our version history [here](https://platform.claude.com/docs/en/api/versioning?sdk=http).

- `"anthropic-beta": optional array of AnthropicBeta`

  Optional header to specify the beta version(s) you want to use.

  - `string`

  - `"computer-use-2024-10-22"`

  - `"computer-use-2025-01-24"`

  - `"output-128k-2025-02-19"`

  - `"mcp-client-2025-04-04"`

  - `"mcp-client-2025-11-20"`

  - `"dev-full-thinking-2025-05-14"`

  - `"interleaved-thinking-2025-05-14"`

  - `"code-execution-2025-05-22"`

  - `"context-1m-2025-08-07"`

  - `"context-management-2025-06-27"`

  - `"model-context-window-exceeded-2025-08-26"`

  - `"fast-mode-2026-02-01"`

  - `"output-300k-2026-03-24"`

  - `"user-profiles-2026-03-24"`

  - `"user-profiles-2026-08-18"`

  - `"user-profiles-2026-09-04"`

  - `"advisor-tool-2026-03-01"`

  - `"managed-agents-2026-04-01"`

  - `"dreaming-2026-04-21"`

  - `"thinking-token-count-2026-05-13"`

  - `"server-side-fallback-2026-06-01"`

  - `"server-side-fallback-2026-07-01"`

  - `"fallback-credit-2026-06-01"`

  - `"fallback-credit-2026-07-01"`

  - `"agent-memory-2026-07-22"`

  - `"mid-conversation-tool-changes-2026-07-01"`

  - `"compact-2026-01-12"`

  - `"computer-use-2025-11-24"`

  - `"mcp-tunnels-2026-06-22"`

  - `"structured-outputs-2025-11-13"`

  - `"task-budgets-2026-03-13"`

  - `"thinking-display-updates-2026-08-18"`

  - `"mid-conversation-output-config-2026-07-01"`

  - `"thinking-binding-controls-2026-08-01"`

  - `"mid-conversation-system-clear-at-2026-08-21"`

  - `"compact-2026-09-04"`

  - `"inline-tools-2026-09-15"`

  - `"mcp-client-2026-09-15"`

  - `"ce-plugins-2026-09-01"`

  - `"spend-limit-reads-2026-09-26"`

  - `"telemetry-destinations-2026-08-11"`

  - `"webhooks-2026-10-07"`

  - `"admin-user-sign-out-2026-10-08"`

  - `"message-threads-2026-08-12"`

  - `"analytics-usage-cost-2026-08-24"`

  - `"experimental-claude-tag-2026-10-21"`

  - `"admin-ip-allowlist-2026-10-22"`

  - `"ce-claude-code-managed-settings-2026-10-06"`

  - `"ce-connectors-2026-09-16"`

  - `"ce-project-tags-2026-10-09"`

  - `"efs-2026-10-01"`

  - `"google-managed-data-controls-2026-09-01"`

  - `"mcp-client-2026-11-21"`

  - `"platform-efs-attestation-2026-11-05"`

  - `"resumption-2026-10-08"`

  - `"thinking-display-titles-2026-12-01"`

  - `"user-profiles-billing-2026-10-01"`

## Body parameters

- `name: string`

  Name of the Workspace.

  minLength: 1, maxLength: 255

- `data_residency: optional BetaDataResidencyCreateConfig or null`

  Data residency configuration for the workspace. If omitted, defaults to `workspace_geo: "us"`, `allowed_inference_geos: "unrestricted"`, and `default_inference_geo: "global"`.

  - `allowed_inference_geos: optional array of BetaAllowedInferenceGeo or "unrestricted" or null`

    Permitted inference geo values. Defaults to 'unrestricted' if omitted, which allows all geos. Use the string 'unrestricted' to allow all geos, or a list of specific geos.

    - `Geos = array of BetaAllowedInferenceGeo`

      - `"global"`

      - `"us"`

    - `"unrestricted"`

  - `default_inference_geo: optional "global" or "us" or null`

    Default inference geo applied when requests omit the parameter. Defaults to 'global' if omitted. Must be a member of `allowed_inference_geos` unless `allowed_inference_geos` is `"unrestricted"`.

    - `"global"`

    - `"us"`

  - `workspace_geo: optional "us" or null`

    Geographic region for workspace data storage. Immutable after creation. Defaults to 'us' if omitted.

- `display_color: optional string or null`

  Hex color code representing the Workspace in the Anthropic Console.

  maxLength: 7, pattern: ^#[0-9A-Fa-f]{6}$

- `external_key_id: optional string or null`

  ID of the customer-managed encryption key (CMEK) configuration to use for this
  Workspace. Setting this field requires CMEK to be enabled for your
  organization. When set, data stored for this Workspace is encrypted with the
  referenced key. Create key configurations with the External Keys API. On
  Claude Platform on AWS the value for an AWS KMS key is the key's ARN, and your
  organization's own key must be a single-Region key in the same Region as the
  Workspace. If that key is outside the Workspace's AWS account, it can be attached
  only by updating an active Workspace. On that platform the key is validated
  against this Workspace when it is attached, so a key-policy problem is reported
  as an error on this request. This field is write-once: once a key is attached to
  a Workspace it cannot be detached or replaced. To rotate key material, rotate
  the underlying key on your cloud KMS; the `external_key_id` stays the same.

- `inference_data_privacy: optional BetaInferenceDataPrivacyCreateParam`

  Where the Workspace's retained inference data and transcript copies go, and whether Anthropic's human review applies. Requires `efs-2026-10-01` in the `anthropic-beta` header. The field can't be null. If you omit it, `human_review` defaults to `enabled`, and both `safeguards_storage` and `transcripts_storage` default to `internal`. With zero data retention, `safeguards_storage` defaults to `none` instead. To set this field, use an OAuth token or an API key that belongs to a user or a service account. An Admin API key can only set `safeguards_storage` to `none`, and only if the organization is on zero data retention and the change doesn't detach storage.

  - `human_review: optional BetaAnthropicHumanReviewParam`

    Whether Anthropic's human review applies to the Workspace. `disabled` needs Anthropic's approval. When omitted, `enabled`. Cannot be null.

    - `type: "disabled" or "enabled"`

      - `"disabled"`

      - `"enabled"`

  - `safeguards_storage: optional BetaStorageMemberParam`

    Where the data Anthropic's safeguards systems retain for the Workspace goes. `external` sends it, once the attach takes effect, to the External Storage that `external_storage_id` names. `internal` means no External Storage: it goes to Anthropic's storage or, on a cloud provider's platform, to that provider's storage. Organizations with zero data retention must use the Console to change to `internal`. For these organizations, `none` turns retention off and detaches this field's External Storage, while changing to `external` turns retention on. If an existing Workspace can't change to `external`, create a new one with that storage. When omitted, `internal`, or `none` with zero data retention. Cannot be null.

    - `BetaInternalStorageParam object`

      No External Storage for this purpose.

      - `type: "internal"`

    - `BetaExternalStorageMemberParam object`

      The organization's External Storage that `external_storage_id` names.

      - `type: "external"`

      - `external_storage_id: string`

        The External Storage ID, which starts with `estrg_`. Through Claude Platform on AWS, storage whose `provider_config.type` is `aws` has its bucket ARN as its ID instead: `arn:<partition>:s3:::<bucket_name>`, where `<partition>` is the partition of the bucket's region.

    - `BetaNoStorageParam object`

      The organization's zero data retention applies. For `safeguards_storage` only.

      - `type: "none"`

  - `transcripts_storage: optional BetaStorageMemberParam`

    Where copies of the Workspace's transcripts and its cases (Anthropic's safety findings about those transcripts) go. `external` sends them, once the attach takes effect, to the External Storage that `external_storage_id` names. `internal` means no External Storage, so no copies are made. When omitted, `internal`. Cannot be null.

- `tags: optional map[string] or null`

  User-defined tags as string key-value pairs. Keys may not begin with `anthropic`.

- `user_profile_id: optional string or null`

  ID of a user profile to attach to the Workspace. Every inference request through the Workspace must then name this user profile; the API rejects a request that names none or a different one. The user profile can't be replaced or removed later, and it can't be deleted until every Workspace that has it is archived.

## Returns

- `BetaWorkspace object`

  - `type: "workspace"`

    Object type.

    For Workspaces, this is always `"workspace"`.

    default: workspace

  - `id: string`

    ID of the Workspace.

  - `archived_at: string or null`

    RFC 3339 datetime string indicating when the Workspace was archived, or `null` if the Workspace is not archived.

    format: date-time

  - `compartment_id: string`

    Identifier for this Workspace's encryption compartment. When you configure an
    AWS KMS customer-managed encryption key (CMEK) that isn't bound to a user
    profile, reference this value in your KMS key-policy condition so the key is
    scoped to this compartment. On GCP and Azure, Anthropic enforces the compartment
    binding automatically; you do not need to reference this value in your key
    configuration. See the CMEK integration guide for the required key
    configuration; unless your organization is on Claude Platform on AWS, it
    includes a separate value used during key validation. On Claude Platform on AWS
    there is no separate validation value: your organization's own key is validated
    against this Workspace's own value when it is attached, so if its key policy
    uses the compartment condition, add this value to it before attaching the key.

  - `created_at: string`

    RFC 3339 datetime string indicating when the Workspace was created.

    format: date-time

  - `data_residency: BetaDataResidency`

    Data residency configuration.

    - `allowed_inference_geos: array of BetaAllowedInferenceGeo or "unrestricted"`

      Permitted inference geo values. 'unrestricted' means all geos are allowed.

      - `Geos = array of BetaAllowedInferenceGeo`

        - `"global"`

        - `"us"`

      - `"unrestricted"`

    - `default_inference_geo: "global" or "us"`

      Default inference geo applied when requests omit the parameter.

      - `"global"`

      - `"us"`

    - `workspace_geo: "us"`

      Geographic region for workspace data storage. Immutable after creation.

  - `display_color: string`

    Hex color code representing the Workspace in the Anthropic Console.

  - `external_key_id: string or null`

    ID of the customer-managed encryption key (CMEK) configuration to use for this
    Workspace. Setting this field requires CMEK to be enabled for your
    organization. When set, data stored for this Workspace is encrypted with the
    referenced key. Create key configurations with the External Keys API. On
    Claude Platform on AWS the value for an AWS KMS key is the key's ARN, and your
    organization's own key must be a single-Region key in the same Region as the
    Workspace. If that key is outside the Workspace's AWS account, it can be attached
    only by updating an active Workspace. On that platform the key is validated
    against this Workspace when it is attached, so a key-policy problem is reported
    as an error on this request. This field is write-once: once a key is attached to
    a Workspace it cannot be detached or replaced. To rotate key material, rotate
    the underlying key on your cloud KMS; the `external_key_id` stays the same.

  - `name: string`

    Name of the Workspace.

  - `tags: map[string]`

    User-defined tags as string key-value pairs. Keys may not begin with `anthropic`.

  - `user_profile_id: string or null`

    ID of the user profile attached to the Workspace, or null if it has none. Every inference request through a Workspace that has a user profile must name that profile.

  - `inference_data_privacy: optional BetaInferenceDataPrivacy`

    Where the Workspace's retained inference data and transcript copies go, and whether Anthropic's human review applies. The API returns this object only if you send `efs-2026-10-01` in the `anthropic-beta` header. The object includes `safeguards_storage` even if your organization doesn't have External Storage enabled. Each of the object's other fields appears only if the corresponding feature is enabled.

    - `human_review: optional BetaAnthropicHumanReview`

      The Workspace's human review setting. Human review is off only while this is `disabled` and Anthropic's approval stands.

      - `type: "disabled" or "enabled"`

        - `"disabled"`

        - `"enabled"`

    - `safeguards_storage: optional BetaStorageMember`

      Where the data Anthropic's safeguards systems retain for the Workspace goes. `external` sends it to the External Storage that `external_storage_id` names. `internal` means no External Storage: it goes to Anthropic's storage or, on a cloud provider's platform, to that provider's storage. `none` means that the organization's zero data retention applies, even if External Storage is still attached. A recent change may not have taken effect yet.

      - `BetaInternalStorage object`

        No External Storage for this purpose.

        - `type: "internal"`

          default: internal

      - `BetaExternalStorageMember object`

        The organization's External Storage that `external_storage_id` names.

        - `type: "external"`

          default: external

        - `external_storage_id: string`

          The External Storage ID, which starts with `estrg_`. Through Claude Platform on AWS, storage whose `provider_config.type` is `aws` has its bucket ARN as its ID instead: `arn:<partition>:s3:::<bucket_name>`, where `<partition>` is the partition of the bucket's region.

      - `BetaNoStorage object`

        The organization's zero data retention applies. For `safeguards_storage` only.

        - `type: "none"`

          default: none

    - `transcripts_storage: optional BetaStorageMember`

      Where copies of the Workspace's transcripts and its cases (Anthropic's safety findings about those transcripts) go. `external` sends them to the External Storage that `external_storage_id` names. `internal` means no External Storage, so no copies are made. A recent change may not have taken effect yet.

## Errors

Any method can also return the general [HTTP errors](https://platform.claude.com/docs/en/api/errors?sdk=http).

Each code below is the value of `error.details.error_code` in the response body.

- `access_transparency_required` (HTTP status 400)

  The request needs Access Transparency, which is off, and can't turn it on. The error's `message` says what to do next.

- `approval_required` (HTTP status 400)

  Turning human review off needs Anthropic's approval for the organization, and the organization doesn't have it. Contact Anthropic support to request approval.

- `baa_confirmation_required` (HTTP status 400)

  The organization has a Business Associate Agreement (BAA), which does not cover Enterprise Frontier Safeguards, so the request changed nothing. Make the change in the Claude Console and confirm that no protected health information (PHI) will be sent to the Workspace.

- `external_key_validation_failed` (HTTP status 400)

  The External Key failed Anthropic's validation, so the request was refused. The message gives the reason, if there is one.

- `external_key_validation_timed_out` (HTTP status 400)

  Anthropic's validation of the External Key did not finish in time, so the request was refused. Wait a moment, then send the request again.

- `external_storage_not_available` (HTTP status 400)

  External Storage isn't available for this Workspace, so only `internal` storage is accepted. The error's `message` says why.

- `grant_required` (HTTP status 400)

  Anthropic has not approved External Storage for the organization, for the Workspace or, for storage bound to a user profile, for that user profile. Contact your Anthropic account team.

- `human_review_not_available` (HTTP status 400)

  Human review can't be set as requested on this Workspace, so the request changed nothing. The error's `message` says what to do instead.

- `human_review_on_with_external_storage` (HTTP status 400)

  The request would leave the Workspace with `inference_data_privacy.safeguards_storage` set to External Storage and `inference_data_privacy.human_review` enabled. Anthropic doesn't offer human review of data in a customer's own storage. Set `human_review` to `disabled`, or `safeguards_storage` to `internal`.

- `invalid_storage_arn` (HTTP status 400)

  On Claude Platform on AWS, the External Storage ID in the request is neither a bucket ARN nor an `estrg_` ID, or is the `estrg_` ID of AWS storage. Name AWS storage by its bucket ARN, `arn:<partition>:s3:::<bucket_name>`, which responses return as its `id`.

- `key_profile_mismatch` (HTTP status 400)

  After this request, the External Key and the Workspace would not have the same user profile. A key and its Workspace must have the same user profile, or both have none.

- `organization_not_eligible` (HTTP status 400)

  The feature isn't offered to this organization. The error's `message` names the kind of organization or, when it names none, says to contact your Anthropic account team.

- `storage_capacity_reached` (HTTP status 400)

  Anthropic has no room for this External Storage at the moment. Contact your Anthropic account team.

- `storage_not_attachable` (HTTP status 400)

  This External Storage can't be attached to the setting named in `field`. The error's `message` says why.

- `storage_profile_mismatch` (HTTP status 400)

  The Workspace's storage and its user profile don't match: the Workspace and its storage must have the same user profile, or both have none.

- `storage_verification_failed` (HTTP status 400)

  The External Storage failed verification, so the request changed nothing. `failed_checks` lists what to fix.

- `transcripts_storage_required` (HTTP status 400)

  The request would leave the Workspace with `inference_data_privacy.human_review` disabled and `inference_data_privacy.transcripts_storage` not set to External Storage. With human review disabled, the organization reviews its own flagged requests, and for this Workspace it can receive them only in that storage.

- `user_profile_not_found` (HTTP status 400)

  The request depends on a user profile that does not exist in the organization or is no longer active. The request either names this user profile by ID, or names a resource, such as an External Key, that is bound to it.

- `workspace_policy_violation` (HTTP status 400)

  The request breaks the organization's Workspace Policy. The message says which rule it broke; an organization admin can see and change the policy in the Console.

- `sandbox_egress_restricted` (HTTP status 403)

  The request came from a Claude sandbox with restricted network access, which is not allowed to make this request. Send it from outside the sandbox, or from a sandbox with unrestricted network access.

- `external_key_changed` (HTTP status 409)

  The external key changed while the request was validating it. Send the request again.

- `authorization_check_unavailable` (HTTP status 503)

  One of the organization's approvals from Anthropic could not be read right now, so nothing was done. Retry, after the `Retry-After` delay if the response gives one.

- `workspace_created_incomplete` (HTTP status 503)

  The Workspace was created, but some of what the request asked for did not take effect, or may not have. Don't send the create again. The error's `message` says what to do with the Workspace at `workspace_id`.

## Example

```bash
curl https://api.anthropic.com/v1/organizations/workspaces \
    -H 'Content-Type: application/json' \
    -H 'anthropic-version: 2026-10-21' \
    -H "Authorization: Bearer $ANTHROPIC_API_KEY" \
    -d '{
          "name": "Workspace Name",
          "display_color": "#6C5BB9",
          "external_key_id": "ekey_01SDCCSbTxrXDpWc1phhtcfK",
          "tags": {
            "env": "prod",
            "team": "platform"
          },
          "user_profile_id": "uprof_01SDCCSbTxrXDpWc1phhtcfK"
        }'
```

### Response (200)

```json
{
  "id": "wrkspc_01AbCdEfGhJkLmNpQrStUvWx",
  "archived_at": "2024-11-01T23:59:27.427722Z",
  "compartment_id": "f8a7b6c5-4d3e-4f1a-8b9c-0d1e2f3a4b5c",
  "created_at": "2024-10-30T23:58:27.427722Z",
  "data_residency": {
    "allowed_inference_geos": "unrestricted",
    "default_inference_geo": "global",
    "workspace_geo": "us"
  },
  "display_color": "#6C5BB9",
  "external_key_id": "ekey_01SDCCSbTxrXDpWc1phhtcfK",
  "name": "Workspace Name",
  "tags": {
    "env": "prod",
    "team": "platform"
  },
  "type": "workspace",
  "user_profile_id": "uprof_01SDCCSbTxrXDpWc1phhtcfK",
  "inference_data_privacy": {
    "human_review": {
      "type": "disabled"
    },
    "safeguards_storage": {
      "type": "internal"
    },
    "transcripts_storage": {
      "type": "internal"
    }
  }
}
```

## Example (Claude Platform on AWS)

```bash
curl https://aws-external-anthropic.$AWS_REGION.api.aws/v1/organizations/workspaces \
    -H 'Content-Type: application/json' \
    -H 'anthropic-version: 2026-10-21' \
    --aws-sigv4 "aws:amz:$AWS_REGION:aws-external-anthropic" \
    --user "$AWS_ACCESS_KEY_ID:$AWS_SECRET_ACCESS_KEY" \
    -H "x-amz-security-token: $AWS_SESSION_TOKEN" \
    -H "anthropic-workspace-id: $ANTHROPIC_AWS_WORKSPACE_ID" \
    -d '{
          "name": "Workspace Name",
          "display_color": "#6C5BB9",
          "external_key_id": "ekey_01SDCCSbTxrXDpWc1phhtcfK",
          "tags": {
            "env": "prod",
            "team": "platform"
          },
          "user_profile_id": "uprof_01SDCCSbTxrXDpWc1phhtcfK"
        }'
```

## Example (Google Cloud, Anthropic managed)

```bash
curl https://claude.googleapis.com/v1/projects/$ANTHROPIC_GOOGLE_CLOUD_PROJECT/locations/global/claudeOrganization/invoke/v1/organizations/workspaces \
    -H 'Content-Type: application/json' \
    -H 'anthropic-version: 2026-10-21' \
    -H "Authorization: Bearer $(gcloud auth application-default print-access-token)" \
    -d '{
          "name": "Workspace Name",
          "display_color": "#6C5BB9",
          "external_key_id": "ekey_01SDCCSbTxrXDpWc1phhtcfK",
          "tags": {
            "env": "prod",
            "team": "platform"
          },
          "user_profile_id": "uprof_01SDCCSbTxrXDpWc1phhtcfK"
        }'
```