---
title: Create Workspace Member
url: https://platform.claude.com/docs/en/api/beta/organization/workspaces/members/add
---

# Create Workspace Member

**POST** `/v1/organizations/workspaces/{workspace_id}/members`

Create Workspace Member

## Path parameters

- `workspace_id: string`

  ID of the Workspace.

## Headers

- `"anthropic-version": optional string`

  The version of the Claude API you want to use.

  Read more about versioning and our version history [here](https://platform.claude.com/docs/en/api/versioning?sdk=http).

## Body parameters

- `user_id: string`

  ID of the User.

- `workspace_role: BetaNoBillingWorkspaceRole`

  Role of the new Workspace Member. Cannot be `workspace_billing`.

  - `"workspace_admin"`

  - `"workspace_developer"`

  - `"workspace_restricted_developer"`

  - `"workspace_user"`

## Returns

- `BetaWorkspaceMember object`

  - `type: "workspace_member"`

    Object type.

    For Workspace Members, this is always `"workspace_member"`.

    default: workspace_member

  - `user_id: string`

    ID of the User.

  - `workspace_id: string`

    ID of the Workspace.

  - `workspace_role: BetaWorkspaceRole`

    Role of the Workspace Member.

    - `"workspace_admin"`

    - `"workspace_billing"`

    - `"workspace_developer"`

    - `"workspace_restricted_developer"`

    - `"workspace_user"`

## Errors

Any method can also return the general [HTTP errors](https://platform.claude.com/docs/en/api/errors?sdk=http).

Each code below is the value of `error.details.error_code` in the response body.

- `workspace_member_limit_exceeded` (HTTP status 400)

  The workspace has reached the member limit that Anthropic set for it.

- `sandbox_egress_restricted` (HTTP status 403)

  The request came from a Claude sandbox with restricted network access, which is not allowed to make this request. Send it from outside the sandbox, or from a sandbox with unrestricted network access.

## Example

```bash
curl https://api.anthropic.com/v1/organizations/workspaces/$WORKSPACE_ID/members \
    -H 'Content-Type: application/json' \
    -H 'anthropic-version: 2026-10-21' \
    -H "Authorization: Bearer $ANTHROPIC_API_KEY" \
    -d '{
          "user_id": "user_01WxYzAbCdEfGhJkMnPqRsTu",
          "workspace_role": "workspace_admin"
        }'
```

### Response (200)

```json
{
  "type": "workspace_member",
  "user_id": "user_01WxYzAbCdEfGhJkMnPqRsTu",
  "workspace_id": "wrkspc_01AbCdEfGhJkLmNpQrStUvWx",
  "workspace_role": "workspace_admin"
}
```