---
title: Credentials
url: https://platform.claude.com/docs/en/api/beta/vaults/credentials
---

# Credentials

## Create a Credential

**POST** `/v1/vaults/{vault_id}/credentials`

Create a Credential

### Path parameters

- `vault_id: string`

  Identifier of the vault to create the credential in.

### Headers

- `"anthropic-version": optional string`

  The version of the Claude API you want to use.

  Read more about versioning and our version history [here](https://platform.claude.com/docs/en/api/versioning?sdk=http).

- `"anthropic-beta": optional array of AnthropicBeta`

  This endpoint is in beta: requests must send `managed-agents-2026-04-01` in this header.

  - `string`

  - `"computer-use-2024-10-22"`

  - `"computer-use-2025-01-24"`

  - `"output-128k-2025-02-19"`

  - `"mcp-client-2025-04-04"`

  - `"mcp-client-2025-11-20"`

  - `"dev-full-thinking-2025-05-14"`

  - `"interleaved-thinking-2025-05-14"`

  - `"code-execution-2025-05-22"`

  - `"context-1m-2025-08-07"`

  - `"context-management-2025-06-27"`

  - `"model-context-window-exceeded-2025-08-26"`

  - `"fast-mode-2026-02-01"`

  - `"output-300k-2026-03-24"`

  - `"user-profiles-2026-03-24"`

  - `"user-profiles-2026-08-18"`

  - `"user-profiles-2026-09-04"`

  - `"advisor-tool-2026-03-01"`

  - `"managed-agents-2026-04-01"`

  - `"dreaming-2026-04-21"`

  - `"thinking-token-count-2026-05-13"`

  - `"server-side-fallback-2026-06-01"`

  - `"server-side-fallback-2026-07-01"`

  - `"fallback-credit-2026-06-01"`

  - `"fallback-credit-2026-07-01"`

  - `"agent-memory-2026-07-22"`

  - `"mid-conversation-tool-changes-2026-07-01"`

  - `"compact-2026-01-12"`

  - `"computer-use-2025-11-24"`

  - `"mcp-tunnels-2026-06-22"`

  - `"structured-outputs-2025-11-13"`

  - `"task-budgets-2026-03-13"`

  - `"thinking-display-updates-2026-08-18"`

  - `"mid-conversation-output-config-2026-07-01"`

  - `"thinking-binding-controls-2026-08-01"`

  - `"mid-conversation-system-clear-at-2026-08-21"`

  - `"compact-2026-09-04"`

  - `"inline-tools-2026-09-15"`

  - `"mcp-client-2026-09-15"`

  - `"ce-plugins-2026-09-01"`

  - `"spend-limit-reads-2026-09-26"`

  - `"telemetry-destinations-2026-08-11"`

  - `"webhooks-2026-10-07"`

  - `"admin-user-sign-out-2026-10-08"`

  - `"message-threads-2026-08-12"`

  - `"analytics-usage-cost-2026-08-24"`

  - `"experimental-claude-tag-2026-10-21"`

  - `"admin-ip-allowlist-2026-10-22"`

  - `"ce-claude-code-managed-settings-2026-10-06"`

  - `"ce-connectors-2026-09-16"`

  - `"ce-project-tags-2026-10-09"`

  - `"efs-2026-10-01"`

  - `"google-managed-data-controls-2026-09-01"`

  - `"mcp-client-2026-11-21"`

  - `"platform-efs-attestation-2026-11-05"`

  - `"resumption-2026-10-08"`

  - `"thinking-display-titles-2026-12-01"`

  - `"user-profiles-billing-2026-10-01"`

- `"anthropic-workspace-id": optional string`

  Optional header to select the Workspace for this request. The value is a Workspace ID (for example, `wrkspc_011CZkZaBF1tNoB5wlCeusgy`).

  Only needed for credentials that can act on more than one Workspace. A credential that belongs to a specific Workspace may omit it; if sent, it must match that Workspace.

### Body parameters

- `auth: BetaManagedAgentsMCPOAuthCreateParams or BetaManagedAgentsStaticBearerCreateParams or BetaManagedAgentsEnvironmentVariableCreateParams`

  Authentication configuration for the credential.

  - `BetaManagedAgentsMCPOAuthCreateParams object`

    Parameters for creating an MCP OAuth credential.

    - `type: "mcp_oauth"`

    - `access_token: string`

      The OAuth access token to send to the MCP server.

      minLength: 1, maxLength: 8192, pattern: ^[^\x00-\x1f\x7f]*$

    - `mcp_server_url: string`

      URL of the MCP server this credential authenticates against.

      minLength: 1, maxLength: 2047

    - `expires_at: optional string or null`

      When `access_token` expires, in RFC 3339.

      Must be in the future.

      format: date-time

    - `refresh: optional BetaManagedAgentsMCPOAuthRefreshParams or null`

      Refresh token configuration, if the credential supports token refresh.

      - `client_id: string`

        The OAuth client ID to use when refreshing the access token. It can't be changed after the credential is created.

        minLength: 1, maxLength: 1024

      - `refresh_token: string`

        The OAuth refresh token that the API uses to get a new access token when the current one expires.

        minLength: 1, maxLength: 8192

      - `token_endpoint: string`

        Token endpoint URL used to refresh the access token.

        minLength: 1, maxLength: 2047

      - `token_endpoint_auth: BetaManagedAgentsTokenEndpointAuthNoneParam or BetaManagedAgentsTokenEndpointAuthBasicParam or BetaManagedAgentsTokenEndpointAuthPostParam`

        - `BetaManagedAgentsTokenEndpointAuthNoneParam object`

          Token endpoint requires no client authentication.

          - `type: "none"`

        - `BetaManagedAgentsTokenEndpointAuthBasicParam object`

          Token endpoint uses HTTP Basic authentication with client credentials.

          - `type: "client_secret_basic"`

          - `client_secret: string`

            The OAuth client secret, sent to `token_endpoint` with HTTP Basic authentication.

            minLength: 1, maxLength: 512

        - `BetaManagedAgentsTokenEndpointAuthPostParam object`

          Token endpoint uses POST body authentication with client credentials.

          - `type: "client_secret_post"`

          - `client_secret: string`

            The OAuth client secret, sent to `token_endpoint` in the POST body.

            minLength: 1, maxLength: 512

      - `resource: optional string or null`

        OAuth resource indicator.

        minLength: 1, maxLength: 2047

      - `scope: optional string or null`

        OAuth scope for the refresh request.

        minLength: 1, maxLength: 8192

  - `BetaManagedAgentsStaticBearerCreateParams object`

    Parameters for creating a static bearer token credential.

    - `type: "static_bearer"`

    - `token: string`

      The static bearer token to send to the MCP server, such as an API key or personal access token.

      minLength: 1, maxLength: 8192, pattern: ^[^\x00-\x1f\x7f]*$

    - `mcp_server_url: string`

      URL of the MCP server this credential authenticates against.

      minLength: 1, maxLength: 2047

  - `BetaManagedAgentsEnvironmentVariableCreateParams object`

    Parameters for creating an environment variable credential.

    - `type: "environment_variable"`

    - `networking: BetaManagedAgentsCredentialNetworkingParams`

      Outbound hosts the secret value is substituted on.

      - `BetaManagedAgentsUnrestrictedCredentialNetworkingParams object`

        Substitute the secret on any host the session's Environment network policy permits egress to. The Environment's network policy is the only boundary on where the secret can reach.

        - `type: "unrestricted"`

      - `BetaManagedAgentsLimitedCredentialNetworkingParams object`

        Substitute the secret only on requests to the listed hosts.

        - `type: "limited"`

        - `allowed_hosts: array of string`

          The destination hosts of the outbound requests that the credential's secret is substituted into.

          Each entry is a bare hostname (`api.example.com`), an IPv4 address (`192.0.2.1`), or a `*.` wildcard (`*.example.com`). URLs, ports, paths, and IPv6 addresses aren't accepted. The list can have up to 16 entries.

    - `secret_name: string`

      Name of the environment variable. Immutable after create.

      minLength: 1, maxLength: 255, pattern: ^[A-Z_][A-Z0-9_]*$

    - `secret_value: string`

      The secret to substitute into the agent's outbound requests. It's write-only and never returned in responses.

      minLength: 1, maxLength: 4096, pattern: ^[^\x00-\x1f\x7f]*$

    - `injection_location: optional BetaManagedAgentsInjectionLocationParams`

      Where in the outbound request the secret value may be substituted.

      - `body: optional boolean`

        Substitute when the placeholder appears in the request body.

      - `header: optional boolean`

        Substitute when the placeholder appears in a request header value.

- `display_name: optional string or null`

  Human-readable name for the credential. Up to 255 characters.

  maxLength: 255

- `metadata: optional map[string]`

  Arbitrary key-value metadata to attach to the credential. Maximum 16 pairs, keys up to 64 chars, values up to 512 chars.

### Returns

- `BetaManagedAgentsCredential object`

  A credential stored in a vault. Sensitive fields are never returned in responses.

  - `type: "vault_credential"`

  - `id: string`

    The unique ID of the credential (`vcrd_...`).

  - `archived_at: string or null`

    When the credential was archived. Null if not archived.

    format: date-time

  - `auth: BetaManagedAgentsMCPOAuthAuthResponse or BetaManagedAgentsStaticBearerAuthResponse or BetaManagedAgentsEnvironmentVariableAuthResponse`

    Authentication configuration for this credential.

    - `BetaManagedAgentsMCPOAuthAuthResponse object`

      OAuth credential details for an MCP server.

      - `type: "mcp_oauth"`

      - `mcp_server_url: string`

        URL of the MCP server this credential authenticates against.

      - `expires_at: optional string or null`

        When the credential's access token expires, in RFC 3339. Absent if the expiry isn't known.

        format: date-time

      - `refresh: optional BetaManagedAgentsMCPOAuthRefreshResponse or null`

        Refresh token configuration, if the credential supports token refresh.

        - `client_id: string`

          The OAuth client ID used when refreshing the access token.

        - `token_endpoint: string`

          Token endpoint URL used to refresh the access token.

        - `token_endpoint_auth: BetaManagedAgentsTokenEndpointAuthNoneResponse or BetaManagedAgentsTokenEndpointAuthBasicResponse or BetaManagedAgentsTokenEndpointAuthPostResponse`

          - `BetaManagedAgentsTokenEndpointAuthNoneResponse object`

            Token endpoint requires no client authentication.

            - `type: "none"`

          - `BetaManagedAgentsTokenEndpointAuthBasicResponse object`

            Token endpoint uses HTTP Basic authentication with client credentials.

            - `type: "client_secret_basic"`

          - `BetaManagedAgentsTokenEndpointAuthPostResponse object`

            Token endpoint uses POST body authentication with client credentials.

            - `type: "client_secret_post"`

        - `resource: optional string or null`

          OAuth resource indicator.

        - `scope: optional string or null`

          OAuth scope for the refresh request.

    - `BetaManagedAgentsStaticBearerAuthResponse object`

      Static bearer token credential details for an MCP server.

      - `type: "static_bearer"`

      - `mcp_server_url: string`

        URL of the MCP server this credential authenticates against.

    - `BetaManagedAgentsEnvironmentVariableAuthResponse object`

      Environment variable credential details. The secret value is never returned.

      - `type: "environment_variable"`

      - `injection_location: BetaManagedAgentsInjectionLocationResponse`

        Where in the outbound request the secret value is substituted.

        - `body: boolean`

          Whether the placeholder is substituted in the request body.

        - `header: boolean`

          Whether the placeholder is substituted in request header values.

      - `networking: BetaManagedAgentsUnrestrictedCredentialNetworkingResponse or BetaManagedAgentsLimitedCredentialNetworkingResponse`

        Outbound hosts the secret value is substituted on.

        - `BetaManagedAgentsUnrestrictedCredentialNetworkingResponse object`

          The secret is substituted on any host the session's Environment network policy permits egress to.

          - `type: "unrestricted"`

        - `BetaManagedAgentsLimitedCredentialNetworkingResponse object`

          The secret is substituted only on requests to the listed hosts.

          - `type: "limited"`

          - `allowed_hosts: array of string`

            The destination hosts of the outbound requests that the credential's secret is substituted into.

            An entry matches the request host exactly. An entry such as `*.example.com` matches any subdomain of `example.com` but not `example.com` itself.

      - `secret_name: string`

        Name of the environment variable.

  - `created_at: string`

    A timestamp in RFC 3339 format

    format: date-time

  - `metadata: map[string]`

    Arbitrary key-value metadata attached to the credential.

  - `updated_at: string`

    A timestamp in RFC 3339 format

    format: date-time

  - `vault_id: string`

    Identifier of the vault this credential belongs to.

  - `display_name: optional string or null`

    Human-readable name for the credential.

### Example

```bash
curl https://api.anthropic.com/v1/vaults/$VAULT_ID/credentials \
    -H 'Content-Type: application/json' \
    -H 'anthropic-version: 2026-10-21' \
    -H 'anthropic-beta: managed-agents-2026-04-01' \
    -H "Authorization: Bearer $ANTHROPIC_API_KEY" \
    -d '{
          "auth": {
            "token": "bearer_exampletoken",
            "mcp_server_url": "https://example-server.modelcontextprotocol.io/sse",
            "type": "static_bearer"
          },
          "display_name": "Example credential",
          "metadata": {
            "environment": "production"
          }
        }'
```

#### Response (200)

```json
{
  "id": "vcrd_011CZkZEMt8gZan2iYPQfSkw",
  "archived_at": null,
  "auth": {
    "mcp_server_url": "https://example-server.modelcontextprotocol.io/sse",
    "type": "static_bearer"
  },
  "created_at": "2026-03-15T10:00:00Z",
  "metadata": {
    "environment": "production"
  },
  "type": "vault_credential",
  "updated_at": "2026-03-15T10:00:00Z",
  "vault_id": "vlt_011CZkZDLs7fYzm1hXNPeRjv",
  "display_name": "Example credential"
}
```

### Example (Claude Platform on AWS)

```bash
curl https://aws-external-anthropic.$AWS_REGION.api.aws/v1/vaults/$VAULT_ID/credentials \
    -H 'Content-Type: application/json' \
    -H 'anthropic-version: 2026-10-21' \
    -H 'anthropic-beta: managed-agents-2026-04-01' \
    --aws-sigv4 "aws:amz:$AWS_REGION:aws-external-anthropic" \
    --user "$AWS_ACCESS_KEY_ID:$AWS_SECRET_ACCESS_KEY" \
    -H "x-amz-security-token: $AWS_SESSION_TOKEN" \
    -H "anthropic-workspace-id: $ANTHROPIC_AWS_WORKSPACE_ID" \
    -d '{
          "auth": {
            "token": "bearer_exampletoken",
            "mcp_server_url": "https://example-server.modelcontextprotocol.io/sse",
            "type": "static_bearer"
          },
          "display_name": "Example credential",
          "metadata": {
            "environment": "production"
          }
        }'
```

### Example (Google Cloud, Anthropic managed)

```bash
curl https://claude.googleapis.com/v1/projects/$ANTHROPIC_GOOGLE_CLOUD_PROJECT/locations/global/workspaces/$ANTHROPIC_GOOGLE_CLOUD_WORKSPACE_ID/invoke/v1/vaults/$VAULT_ID/credentials \
    -H 'Content-Type: application/json' \
    -H 'anthropic-version: 2026-10-21' \
    -H 'anthropic-beta: managed-agents-2026-04-01' \
    -H "Authorization: Bearer $(gcloud auth application-default print-access-token)" \
    -d '{
          "auth": {
            "token": "bearer_exampletoken",
            "mcp_server_url": "https://example-server.modelcontextprotocol.io/sse",
            "type": "static_bearer"
          },
          "display_name": "Example credential",
          "metadata": {
            "environment": "production"
          }
        }'
```

## List Credentials

**GET** `/v1/vaults/{vault_id}/credentials`

List Credentials

### Path parameters

- `vault_id: string`

  Identifier of the vault to list credentials for.

### Query parameters

- `include_archived: optional boolean`

  Whether to include archived credentials in the results. Defaults to `false`.

- `limit: optional number`

  Maximum number of credentials to return per page. Defaults to 20, maximum 100.

  format: int32, maximum: 100

- `page: optional string`

  The `next_page` value from a previous [List Credentials](https://platform.claude.com/docs/en/api/beta/vaults/credentials/list?sdk=http) response, to get the next page. Leave it out to get the first page.

### Headers

- `"anthropic-version": optional string`

  The version of the Claude API you want to use.

  Read more about versioning and our version history [here](https://platform.claude.com/docs/en/api/versioning?sdk=http).

- `"anthropic-beta": optional array of AnthropicBeta`

  This endpoint is in beta: requests must send `managed-agents-2026-04-01` in this header.

  - `string`

  - `"computer-use-2024-10-22"`

  - `"computer-use-2025-01-24"`

  - `"output-128k-2025-02-19"`

  - `"mcp-client-2025-04-04"`

  - `"mcp-client-2025-11-20"`

  - `"dev-full-thinking-2025-05-14"`

  - `"interleaved-thinking-2025-05-14"`

  - `"code-execution-2025-05-22"`

  - `"context-1m-2025-08-07"`

  - `"context-management-2025-06-27"`

  - `"model-context-window-exceeded-2025-08-26"`

  - `"fast-mode-2026-02-01"`

  - `"output-300k-2026-03-24"`

  - `"user-profiles-2026-03-24"`

  - `"user-profiles-2026-08-18"`

  - `"user-profiles-2026-09-04"`

  - `"advisor-tool-2026-03-01"`

  - `"managed-agents-2026-04-01"`

  - `"dreaming-2026-04-21"`

  - `"thinking-token-count-2026-05-13"`

  - `"server-side-fallback-2026-06-01"`

  - `"server-side-fallback-2026-07-01"`

  - `"fallback-credit-2026-06-01"`

  - `"fallback-credit-2026-07-01"`

  - `"agent-memory-2026-07-22"`

  - `"mid-conversation-tool-changes-2026-07-01"`

  - `"compact-2026-01-12"`

  - `"computer-use-2025-11-24"`

  - `"mcp-tunnels-2026-06-22"`

  - `"structured-outputs-2025-11-13"`

  - `"task-budgets-2026-03-13"`

  - `"thinking-display-updates-2026-08-18"`

  - `"mid-conversation-output-config-2026-07-01"`

  - `"thinking-binding-controls-2026-08-01"`

  - `"mid-conversation-system-clear-at-2026-08-21"`

  - `"compact-2026-09-04"`

  - `"inline-tools-2026-09-15"`

  - `"mcp-client-2026-09-15"`

  - `"ce-plugins-2026-09-01"`

  - `"spend-limit-reads-2026-09-26"`

  - `"telemetry-destinations-2026-08-11"`

  - `"webhooks-2026-10-07"`

  - `"admin-user-sign-out-2026-10-08"`

  - `"message-threads-2026-08-12"`

  - `"analytics-usage-cost-2026-08-24"`

  - `"experimental-claude-tag-2026-10-21"`

  - `"admin-ip-allowlist-2026-10-22"`

  - `"ce-claude-code-managed-settings-2026-10-06"`

  - `"ce-connectors-2026-09-16"`

  - `"ce-project-tags-2026-10-09"`

  - `"efs-2026-10-01"`

  - `"google-managed-data-controls-2026-09-01"`

  - `"mcp-client-2026-11-21"`

  - `"platform-efs-attestation-2026-11-05"`

  - `"resumption-2026-10-08"`

  - `"thinking-display-titles-2026-12-01"`

  - `"user-profiles-billing-2026-10-01"`

- `"anthropic-workspace-id": optional string`

  Optional header to select the Workspace for this request. The value is a Workspace ID (for example, `wrkspc_011CZkZaBF1tNoB5wlCeusgy`).

  Only needed for credentials that can act on more than one Workspace. A credential that belongs to a specific Workspace may omit it; if sent, it must match that Workspace.

### Returns

- `data: optional array of BetaManagedAgentsCredential`

  The credentials on this page, newest first.

  - `type: "vault_credential"`

  - `id: string`

    The unique ID of the credential (`vcrd_...`).

  - `archived_at: string or null`

    When the credential was archived. Null if not archived.

    format: date-time

  - `auth: BetaManagedAgentsMCPOAuthAuthResponse or BetaManagedAgentsStaticBearerAuthResponse or BetaManagedAgentsEnvironmentVariableAuthResponse`

    Authentication configuration for this credential.

    - `BetaManagedAgentsMCPOAuthAuthResponse object`

      OAuth credential details for an MCP server.

      - `type: "mcp_oauth"`

      - `mcp_server_url: string`

        URL of the MCP server this credential authenticates against.

      - `expires_at: optional string or null`

        When the credential's access token expires, in RFC 3339. Absent if the expiry isn't known.

        format: date-time

      - `refresh: optional BetaManagedAgentsMCPOAuthRefreshResponse or null`

        Refresh token configuration, if the credential supports token refresh.

        - `client_id: string`

          The OAuth client ID used when refreshing the access token.

        - `token_endpoint: string`

          Token endpoint URL used to refresh the access token.

        - `token_endpoint_auth: BetaManagedAgentsTokenEndpointAuthNoneResponse or BetaManagedAgentsTokenEndpointAuthBasicResponse or BetaManagedAgentsTokenEndpointAuthPostResponse`

          - `BetaManagedAgentsTokenEndpointAuthNoneResponse object`

            Token endpoint requires no client authentication.

            - `type: "none"`

          - `BetaManagedAgentsTokenEndpointAuthBasicResponse object`

            Token endpoint uses HTTP Basic authentication with client credentials.

            - `type: "client_secret_basic"`

          - `BetaManagedAgentsTokenEndpointAuthPostResponse object`

            Token endpoint uses POST body authentication with client credentials.

            - `type: "client_secret_post"`

        - `resource: optional string or null`

          OAuth resource indicator.

        - `scope: optional string or null`

          OAuth scope for the refresh request.

    - `BetaManagedAgentsStaticBearerAuthResponse object`

      Static bearer token credential details for an MCP server.

      - `type: "static_bearer"`

      - `mcp_server_url: string`

        URL of the MCP server this credential authenticates against.

    - `BetaManagedAgentsEnvironmentVariableAuthResponse object`

      Environment variable credential details. The secret value is never returned.

      - `type: "environment_variable"`

      - `injection_location: BetaManagedAgentsInjectionLocationResponse`

        Where in the outbound request the secret value is substituted.

        - `body: boolean`

          Whether the placeholder is substituted in the request body.

        - `header: boolean`

          Whether the placeholder is substituted in request header values.

      - `networking: BetaManagedAgentsUnrestrictedCredentialNetworkingResponse or BetaManagedAgentsLimitedCredentialNetworkingResponse`

        Outbound hosts the secret value is substituted on.

        - `BetaManagedAgentsUnrestrictedCredentialNetworkingResponse object`

          The secret is substituted on any host the session's Environment network policy permits egress to.

          - `type: "unrestricted"`

        - `BetaManagedAgentsLimitedCredentialNetworkingResponse object`

          The secret is substituted only on requests to the listed hosts.

          - `type: "limited"`

          - `allowed_hosts: array of string`

            The destination hosts of the outbound requests that the credential's secret is substituted into.

            An entry matches the request host exactly. An entry such as `*.example.com` matches any subdomain of `example.com` but not `example.com` itself.

      - `secret_name: string`

        Name of the environment variable.

  - `created_at: string`

    A timestamp in RFC 3339 format

    format: date-time

  - `metadata: map[string]`

    Arbitrary key-value metadata attached to the credential.

  - `updated_at: string`

    A timestamp in RFC 3339 format

    format: date-time

  - `vault_id: string`

    Identifier of the vault this credential belongs to.

  - `display_name: optional string or null`

    Human-readable name for the credential.

- `next_page: optional string or null`

  Pagination token for the next page, or null if no more results.

### Example

```bash
curl https://api.anthropic.com/v1/vaults/$VAULT_ID/credentials \
    -H 'anthropic-version: 2026-10-21' \
    -H 'anthropic-beta: managed-agents-2026-04-01' \
    -H "Authorization: Bearer $ANTHROPIC_API_KEY"
```

#### Response (200)

```json
{
  "data": [
    {
      "id": "vcrd_011CZkZEMt8gZan2iYPQfSkw",
      "archived_at": null,
      "auth": {
        "mcp_server_url": "https://example-server.modelcontextprotocol.io/sse",
        "type": "static_bearer"
      },
      "created_at": "2026-03-15T10:00:00Z",
      "metadata": {
        "environment": "production"
      },
      "type": "vault_credential",
      "updated_at": "2026-03-15T10:00:00Z",
      "vault_id": "vlt_011CZkZDLs7fYzm1hXNPeRjv",
      "display_name": "Example credential"
    }
  ],
  "next_page": "page_MjAyNS0wNS0xNFQwMDowMDowMFo="
}
```

### Example (Claude Platform on AWS)

```bash
curl https://aws-external-anthropic.$AWS_REGION.api.aws/v1/vaults/$VAULT_ID/credentials \
    -H 'anthropic-version: 2026-10-21' \
    -H 'anthropic-beta: managed-agents-2026-04-01' \
    --aws-sigv4 "aws:amz:$AWS_REGION:aws-external-anthropic" \
    --user "$AWS_ACCESS_KEY_ID:$AWS_SECRET_ACCESS_KEY" \
    -H "x-amz-security-token: $AWS_SESSION_TOKEN" \
    -H "anthropic-workspace-id: $ANTHROPIC_AWS_WORKSPACE_ID"
```

### Example (Google Cloud, Anthropic managed)

```bash
curl https://claude.googleapis.com/v1/projects/$ANTHROPIC_GOOGLE_CLOUD_PROJECT/locations/global/workspaces/$ANTHROPIC_GOOGLE_CLOUD_WORKSPACE_ID/invoke/v1/vaults/$VAULT_ID/credentials \
    -H 'anthropic-version: 2026-10-21' \
    -H 'anthropic-beta: managed-agents-2026-04-01' \
    -H "Authorization: Bearer $(gcloud auth application-default print-access-token)"
```

## Retrieve a Credential

**GET** `/v1/vaults/{vault_id}/credentials/{credential_id}`

Retrieve a Credential

### Path parameters

- `vault_id: string`

  Identifier of the vault containing the credential.

- `credential_id: string`

  Unique identifier of the credential to retrieve.

### Headers

- `"anthropic-version": optional string`

  The version of the Claude API you want to use.

  Read more about versioning and our version history [here](https://platform.claude.com/docs/en/api/versioning?sdk=http).

- `"anthropic-beta": optional array of AnthropicBeta`

  This endpoint is in beta: requests must send `managed-agents-2026-04-01` in this header.

  - `string`

  - `"computer-use-2024-10-22"`

  - `"computer-use-2025-01-24"`

  - `"output-128k-2025-02-19"`

  - `"mcp-client-2025-04-04"`

  - `"mcp-client-2025-11-20"`

  - `"dev-full-thinking-2025-05-14"`

  - `"interleaved-thinking-2025-05-14"`

  - `"code-execution-2025-05-22"`

  - `"context-1m-2025-08-07"`

  - `"context-management-2025-06-27"`

  - `"model-context-window-exceeded-2025-08-26"`

  - `"fast-mode-2026-02-01"`

  - `"output-300k-2026-03-24"`

  - `"user-profiles-2026-03-24"`

  - `"user-profiles-2026-08-18"`

  - `"user-profiles-2026-09-04"`

  - `"advisor-tool-2026-03-01"`

  - `"managed-agents-2026-04-01"`

  - `"dreaming-2026-04-21"`

  - `"thinking-token-count-2026-05-13"`

  - `"server-side-fallback-2026-06-01"`

  - `"server-side-fallback-2026-07-01"`

  - `"fallback-credit-2026-06-01"`

  - `"fallback-credit-2026-07-01"`

  - `"agent-memory-2026-07-22"`

  - `"mid-conversation-tool-changes-2026-07-01"`

  - `"compact-2026-01-12"`

  - `"computer-use-2025-11-24"`

  - `"mcp-tunnels-2026-06-22"`

  - `"structured-outputs-2025-11-13"`

  - `"task-budgets-2026-03-13"`

  - `"thinking-display-updates-2026-08-18"`

  - `"mid-conversation-output-config-2026-07-01"`

  - `"thinking-binding-controls-2026-08-01"`

  - `"mid-conversation-system-clear-at-2026-08-21"`

  - `"compact-2026-09-04"`

  - `"inline-tools-2026-09-15"`

  - `"mcp-client-2026-09-15"`

  - `"ce-plugins-2026-09-01"`

  - `"spend-limit-reads-2026-09-26"`

  - `"telemetry-destinations-2026-08-11"`

  - `"webhooks-2026-10-07"`

  - `"admin-user-sign-out-2026-10-08"`

  - `"message-threads-2026-08-12"`

  - `"analytics-usage-cost-2026-08-24"`

  - `"experimental-claude-tag-2026-10-21"`

  - `"admin-ip-allowlist-2026-10-22"`

  - `"ce-claude-code-managed-settings-2026-10-06"`

  - `"ce-connectors-2026-09-16"`

  - `"ce-project-tags-2026-10-09"`

  - `"efs-2026-10-01"`

  - `"google-managed-data-controls-2026-09-01"`

  - `"mcp-client-2026-11-21"`

  - `"platform-efs-attestation-2026-11-05"`

  - `"resumption-2026-10-08"`

  - `"thinking-display-titles-2026-12-01"`

  - `"user-profiles-billing-2026-10-01"`

- `"anthropic-workspace-id": optional string`

  Optional header to select the Workspace for this request. The value is a Workspace ID (for example, `wrkspc_011CZkZaBF1tNoB5wlCeusgy`).

  Only needed for credentials that can act on more than one Workspace. A credential that belongs to a specific Workspace may omit it; if sent, it must match that Workspace.

### Returns

- `BetaManagedAgentsCredential object`

  A credential stored in a vault. Sensitive fields are never returned in responses.

  - `type: "vault_credential"`

  - `id: string`

    The unique ID of the credential (`vcrd_...`).

  - `archived_at: string or null`

    When the credential was archived. Null if not archived.

    format: date-time

  - `auth: BetaManagedAgentsMCPOAuthAuthResponse or BetaManagedAgentsStaticBearerAuthResponse or BetaManagedAgentsEnvironmentVariableAuthResponse`

    Authentication configuration for this credential.

    - `BetaManagedAgentsMCPOAuthAuthResponse object`

      OAuth credential details for an MCP server.

      - `type: "mcp_oauth"`

      - `mcp_server_url: string`

        URL of the MCP server this credential authenticates against.

      - `expires_at: optional string or null`

        When the credential's access token expires, in RFC 3339. Absent if the expiry isn't known.

        format: date-time

      - `refresh: optional BetaManagedAgentsMCPOAuthRefreshResponse or null`

        Refresh token configuration, if the credential supports token refresh.

        - `client_id: string`

          The OAuth client ID used when refreshing the access token.

        - `token_endpoint: string`

          Token endpoint URL used to refresh the access token.

        - `token_endpoint_auth: BetaManagedAgentsTokenEndpointAuthNoneResponse or BetaManagedAgentsTokenEndpointAuthBasicResponse or BetaManagedAgentsTokenEndpointAuthPostResponse`

          - `BetaManagedAgentsTokenEndpointAuthNoneResponse object`

            Token endpoint requires no client authentication.

            - `type: "none"`

          - `BetaManagedAgentsTokenEndpointAuthBasicResponse object`

            Token endpoint uses HTTP Basic authentication with client credentials.

            - `type: "client_secret_basic"`

          - `BetaManagedAgentsTokenEndpointAuthPostResponse object`

            Token endpoint uses POST body authentication with client credentials.

            - `type: "client_secret_post"`

        - `resource: optional string or null`

          OAuth resource indicator.

        - `scope: optional string or null`

          OAuth scope for the refresh request.

    - `BetaManagedAgentsStaticBearerAuthResponse object`

      Static bearer token credential details for an MCP server.

      - `type: "static_bearer"`

      - `mcp_server_url: string`

        URL of the MCP server this credential authenticates against.

    - `BetaManagedAgentsEnvironmentVariableAuthResponse object`

      Environment variable credential details. The secret value is never returned.

      - `type: "environment_variable"`

      - `injection_location: BetaManagedAgentsInjectionLocationResponse`

        Where in the outbound request the secret value is substituted.

        - `body: boolean`

          Whether the placeholder is substituted in the request body.

        - `header: boolean`

          Whether the placeholder is substituted in request header values.

      - `networking: BetaManagedAgentsUnrestrictedCredentialNetworkingResponse or BetaManagedAgentsLimitedCredentialNetworkingResponse`

        Outbound hosts the secret value is substituted on.

        - `BetaManagedAgentsUnrestrictedCredentialNetworkingResponse object`

          The secret is substituted on any host the session's Environment network policy permits egress to.

          - `type: "unrestricted"`

        - `BetaManagedAgentsLimitedCredentialNetworkingResponse object`

          The secret is substituted only on requests to the listed hosts.

          - `type: "limited"`

          - `allowed_hosts: array of string`

            The destination hosts of the outbound requests that the credential's secret is substituted into.

            An entry matches the request host exactly. An entry such as `*.example.com` matches any subdomain of `example.com` but not `example.com` itself.

      - `secret_name: string`

        Name of the environment variable.

  - `created_at: string`

    A timestamp in RFC 3339 format

    format: date-time

  - `metadata: map[string]`

    Arbitrary key-value metadata attached to the credential.

  - `updated_at: string`

    A timestamp in RFC 3339 format

    format: date-time

  - `vault_id: string`

    Identifier of the vault this credential belongs to.

  - `display_name: optional string or null`

    Human-readable name for the credential.

### Example

```bash
curl https://api.anthropic.com/v1/vaults/$VAULT_ID/credentials/$CREDENTIAL_ID \
    -H 'anthropic-version: 2026-10-21' \
    -H 'anthropic-beta: managed-agents-2026-04-01' \
    -H "Authorization: Bearer $ANTHROPIC_API_KEY"
```

#### Response (200)

```json
{
  "id": "vcrd_011CZkZEMt8gZan2iYPQfSkw",
  "archived_at": null,
  "auth": {
    "mcp_server_url": "https://example-server.modelcontextprotocol.io/sse",
    "type": "static_bearer"
  },
  "created_at": "2026-03-15T10:00:00Z",
  "metadata": {
    "environment": "production"
  },
  "type": "vault_credential",
  "updated_at": "2026-03-15T10:00:00Z",
  "vault_id": "vlt_011CZkZDLs7fYzm1hXNPeRjv",
  "display_name": "Example credential"
}
```

### Example (Claude Platform on AWS)

```bash
curl https://aws-external-anthropic.$AWS_REGION.api.aws/v1/vaults/$VAULT_ID/credentials/$CREDENTIAL_ID \
    -H 'anthropic-version: 2026-10-21' \
    -H 'anthropic-beta: managed-agents-2026-04-01' \
    --aws-sigv4 "aws:amz:$AWS_REGION:aws-external-anthropic" \
    --user "$AWS_ACCESS_KEY_ID:$AWS_SECRET_ACCESS_KEY" \
    -H "x-amz-security-token: $AWS_SESSION_TOKEN" \
    -H "anthropic-workspace-id: $ANTHROPIC_AWS_WORKSPACE_ID"
```

### Example (Google Cloud, Anthropic managed)

```bash
curl https://claude.googleapis.com/v1/projects/$ANTHROPIC_GOOGLE_CLOUD_PROJECT/locations/global/workspaces/$ANTHROPIC_GOOGLE_CLOUD_WORKSPACE_ID/invoke/v1/vaults/$VAULT_ID/credentials/$CREDENTIAL_ID \
    -H 'anthropic-version: 2026-10-21' \
    -H 'anthropic-beta: managed-agents-2026-04-01' \
    -H "Authorization: Bearer $(gcloud auth application-default print-access-token)"
```

## Update a Credential

**POST** `/v1/vaults/{vault_id}/credentials/{credential_id}`

Update a Credential

### Path parameters

- `vault_id: string`

  Identifier of the vault containing the credential.

- `credential_id: string`

  Unique identifier of the credential to update.

### Headers

- `"anthropic-version": optional string`

  The version of the Claude API you want to use.

  Read more about versioning and our version history [here](https://platform.claude.com/docs/en/api/versioning?sdk=http).

- `"anthropic-beta": optional array of AnthropicBeta`

  This endpoint is in beta: requests must send `managed-agents-2026-04-01` in this header.

  - `string`

  - `"computer-use-2024-10-22"`

  - `"computer-use-2025-01-24"`

  - `"output-128k-2025-02-19"`

  - `"mcp-client-2025-04-04"`

  - `"mcp-client-2025-11-20"`

  - `"dev-full-thinking-2025-05-14"`

  - `"interleaved-thinking-2025-05-14"`

  - `"code-execution-2025-05-22"`

  - `"context-1m-2025-08-07"`

  - `"context-management-2025-06-27"`

  - `"model-context-window-exceeded-2025-08-26"`

  - `"fast-mode-2026-02-01"`

  - `"output-300k-2026-03-24"`

  - `"user-profiles-2026-03-24"`

  - `"user-profiles-2026-08-18"`

  - `"user-profiles-2026-09-04"`

  - `"advisor-tool-2026-03-01"`

  - `"managed-agents-2026-04-01"`

  - `"dreaming-2026-04-21"`

  - `"thinking-token-count-2026-05-13"`

  - `"server-side-fallback-2026-06-01"`

  - `"server-side-fallback-2026-07-01"`

  - `"fallback-credit-2026-06-01"`

  - `"fallback-credit-2026-07-01"`

  - `"agent-memory-2026-07-22"`

  - `"mid-conversation-tool-changes-2026-07-01"`

  - `"compact-2026-01-12"`

  - `"computer-use-2025-11-24"`

  - `"mcp-tunnels-2026-06-22"`

  - `"structured-outputs-2025-11-13"`

  - `"task-budgets-2026-03-13"`

  - `"thinking-display-updates-2026-08-18"`

  - `"mid-conversation-output-config-2026-07-01"`

  - `"thinking-binding-controls-2026-08-01"`

  - `"mid-conversation-system-clear-at-2026-08-21"`

  - `"compact-2026-09-04"`

  - `"inline-tools-2026-09-15"`

  - `"mcp-client-2026-09-15"`

  - `"ce-plugins-2026-09-01"`

  - `"spend-limit-reads-2026-09-26"`

  - `"telemetry-destinations-2026-08-11"`

  - `"webhooks-2026-10-07"`

  - `"admin-user-sign-out-2026-10-08"`

  - `"message-threads-2026-08-12"`

  - `"analytics-usage-cost-2026-08-24"`

  - `"experimental-claude-tag-2026-10-21"`

  - `"admin-ip-allowlist-2026-10-22"`

  - `"ce-claude-code-managed-settings-2026-10-06"`

  - `"ce-connectors-2026-09-16"`

  - `"ce-project-tags-2026-10-09"`

  - `"efs-2026-10-01"`

  - `"google-managed-data-controls-2026-09-01"`

  - `"mcp-client-2026-11-21"`

  - `"platform-efs-attestation-2026-11-05"`

  - `"resumption-2026-10-08"`

  - `"thinking-display-titles-2026-12-01"`

  - `"user-profiles-billing-2026-10-01"`

- `"anthropic-workspace-id": optional string`

  Optional header to select the Workspace for this request. The value is a Workspace ID (for example, `wrkspc_011CZkZaBF1tNoB5wlCeusgy`).

  Only needed for credentials that can act on more than one Workspace. A credential that belongs to a specific Workspace may omit it; if sent, it must match that Workspace.

### Body parameters

- `auth: optional BetaManagedAgentsMCPOAuthUpdateParams or BetaManagedAgentsStaticBearerUpdateParams or BetaManagedAgentsEnvironmentVariableUpdateParams`

  New authentication settings for the credential. The `type` must match the credential's current type, which can't be changed.

  - `BetaManagedAgentsMCPOAuthUpdateParams object`

    Parameters for updating an MCP OAuth credential. The `mcp_server_url` is immutable.

    - `type: "mcp_oauth"`

    - `access_token: optional string or null`

      The new OAuth access token to replace the stored one.

      minLength: 1, maxLength: 8192, pattern: ^[^\x00-\x1f\x7f]*$

    - `expires_at: optional string or null`

      When the credential's access token expires, in RFC 3339. Leave it out to keep the stored expiry.

      If you send a new `access_token`, send its `expires_at` too, or the new token keeps the old expiry.

      Must be in the future.

      format: date-time

    - `refresh: optional BetaManagedAgentsMCPOAuthRefreshUpdateParams or null`

      Updated refresh token configuration.

      - `refresh_token: optional string or null`

        The new OAuth refresh token to replace the stored one.

        minLength: 1, maxLength: 8192

      - `scope: optional string or null`

        The new OAuth scope for refresh requests. Send an empty string to clear the stored scope.

        maxLength: 8192

      - `token_endpoint_auth: optional BetaManagedAgentsTokenEndpointAuthBasicUpdateParam or BetaManagedAgentsTokenEndpointAuthPostUpdateParam`

        - `BetaManagedAgentsTokenEndpointAuthBasicUpdateParam object`

          Updated HTTP Basic authentication parameters for the token endpoint.

          - `type: "client_secret_basic"`

          - `client_secret: optional string or null`

            A new OAuth client secret to replace the stored one.

            The credential must already use `client_secret_basic` or `client_secret_post`. It keeps its current `token_endpoint_auth` type, even if the `type` sent with this secret is the other one.

            minLength: 1, maxLength: 512

        - `BetaManagedAgentsTokenEndpointAuthPostUpdateParam object`

          Updated POST body authentication parameters for the token endpoint.

          - `type: "client_secret_post"`

          - `client_secret: optional string or null`

            A new OAuth client secret to replace the stored one.

            The credential must already use `client_secret_basic` or `client_secret_post`. It keeps its current `token_endpoint_auth` type, even if the `type` sent with this secret is the other one.

            minLength: 1, maxLength: 512

  - `BetaManagedAgentsStaticBearerUpdateParams object`

    Parameters for updating a static bearer token credential. The `mcp_server_url` is immutable.

    - `type: "static_bearer"`

    - `token: optional string or null`

      The new static bearer token to replace the stored one.

      minLength: 1, maxLength: 8192, pattern: ^[^\x00-\x1f\x7f]*$

  - `BetaManagedAgentsEnvironmentVariableUpdateParams object`

    Parameters for updating an environment variable credential. `secret_name` is immutable.

    - `type: "environment_variable"`

    - `injection_location: optional BetaManagedAgentsInjectionLocationUpdateParams`

      Updated injection location.

      - `body: optional boolean`

        Substitute when the placeholder appears in the request body.

      - `header: optional boolean`

        Substitute when the placeholder appears in a request header value.

    - `networking: optional BetaManagedAgentsCredentialNetworkingParams or null`

      The new networking scope, which replaces the stored one as a whole.

      - `BetaManagedAgentsUnrestrictedCredentialNetworkingParams object`

        Substitute the secret on any host the session's Environment network policy permits egress to. The Environment's network policy is the only boundary on where the secret can reach.

        - `type: "unrestricted"`

      - `BetaManagedAgentsLimitedCredentialNetworkingParams object`

        Substitute the secret only on requests to the listed hosts.

        - `type: "limited"`

        - `allowed_hosts: array of string`

          The destination hosts of the outbound requests that the credential's secret is substituted into.

          Each entry is a bare hostname (`api.example.com`), an IPv4 address (`192.0.2.1`), or a `*.` wildcard (`*.example.com`). URLs, ports, paths, and IPv6 addresses aren't accepted. The list can have up to 16 entries.

    - `secret_value: optional string or null`

      The new secret value to replace the stored one.

      minLength: 1, maxLength: 4096, pattern: ^[^\x00-\x1f\x7f]*$

- `display_name: optional string or null`

  Updated human-readable name for the credential. 1-255 characters.

  minLength: 1, maxLength: 255

- `metadata: optional map[string] or null`

  Metadata patch. Set a key to a string to upsert it, or to null to delete it. Omitted keys are preserved.

### Returns

- `BetaManagedAgentsCredential object`

  A credential stored in a vault. Sensitive fields are never returned in responses.

  - `type: "vault_credential"`

  - `id: string`

    The unique ID of the credential (`vcrd_...`).

  - `archived_at: string or null`

    When the credential was archived. Null if not archived.

    format: date-time

  - `auth: BetaManagedAgentsMCPOAuthAuthResponse or BetaManagedAgentsStaticBearerAuthResponse or BetaManagedAgentsEnvironmentVariableAuthResponse`

    Authentication configuration for this credential.

    - `BetaManagedAgentsMCPOAuthAuthResponse object`

      OAuth credential details for an MCP server.

      - `type: "mcp_oauth"`

      - `mcp_server_url: string`

        URL of the MCP server this credential authenticates against.

      - `expires_at: optional string or null`

        When the credential's access token expires, in RFC 3339. Absent if the expiry isn't known.

        format: date-time

      - `refresh: optional BetaManagedAgentsMCPOAuthRefreshResponse or null`

        Refresh token configuration, if the credential supports token refresh.

        - `client_id: string`

          The OAuth client ID used when refreshing the access token.

        - `token_endpoint: string`

          Token endpoint URL used to refresh the access token.

        - `token_endpoint_auth: BetaManagedAgentsTokenEndpointAuthNoneResponse or BetaManagedAgentsTokenEndpointAuthBasicResponse or BetaManagedAgentsTokenEndpointAuthPostResponse`

          - `BetaManagedAgentsTokenEndpointAuthNoneResponse object`

            Token endpoint requires no client authentication.

            - `type: "none"`

          - `BetaManagedAgentsTokenEndpointAuthBasicResponse object`

            Token endpoint uses HTTP Basic authentication with client credentials.

            - `type: "client_secret_basic"`

          - `BetaManagedAgentsTokenEndpointAuthPostResponse object`

            Token endpoint uses POST body authentication with client credentials.

            - `type: "client_secret_post"`

        - `resource: optional string or null`

          OAuth resource indicator.

        - `scope: optional string or null`

          OAuth scope for the refresh request.

    - `BetaManagedAgentsStaticBearerAuthResponse object`

      Static bearer token credential details for an MCP server.

      - `type: "static_bearer"`

      - `mcp_server_url: string`

        URL of the MCP server this credential authenticates against.

    - `BetaManagedAgentsEnvironmentVariableAuthResponse object`

      Environment variable credential details. The secret value is never returned.

      - `type: "environment_variable"`

      - `injection_location: BetaManagedAgentsInjectionLocationResponse`

        Where in the outbound request the secret value is substituted.

        - `body: boolean`

          Whether the placeholder is substituted in the request body.

        - `header: boolean`

          Whether the placeholder is substituted in request header values.

      - `networking: BetaManagedAgentsUnrestrictedCredentialNetworkingResponse or BetaManagedAgentsLimitedCredentialNetworkingResponse`

        Outbound hosts the secret value is substituted on.

        - `BetaManagedAgentsUnrestrictedCredentialNetworkingResponse object`

          The secret is substituted on any host the session's Environment network policy permits egress to.

          - `type: "unrestricted"`

        - `BetaManagedAgentsLimitedCredentialNetworkingResponse object`

          The secret is substituted only on requests to the listed hosts.

          - `type: "limited"`

          - `allowed_hosts: array of string`

            The destination hosts of the outbound requests that the credential's secret is substituted into.

            An entry matches the request host exactly. An entry such as `*.example.com` matches any subdomain of `example.com` but not `example.com` itself.

      - `secret_name: string`

        Name of the environment variable.

  - `created_at: string`

    A timestamp in RFC 3339 format

    format: date-time

  - `metadata: map[string]`

    Arbitrary key-value metadata attached to the credential.

  - `updated_at: string`

    A timestamp in RFC 3339 format

    format: date-time

  - `vault_id: string`

    Identifier of the vault this credential belongs to.

  - `display_name: optional string or null`

    Human-readable name for the credential.

### Example

```bash
curl https://api.anthropic.com/v1/vaults/$VAULT_ID/credentials/$CREDENTIAL_ID \
    -H 'Content-Type: application/json' \
    -H 'anthropic-version: 2026-10-21' \
    -H 'anthropic-beta: managed-agents-2026-04-01' \
    -H "Authorization: Bearer $ANTHROPIC_API_KEY" \
    -d '{
          "display_name": "Example credential",
          "metadata": {
            "environment": "production"
          }
        }'
```

#### Response (200)

```json
{
  "id": "vcrd_011CZkZEMt8gZan2iYPQfSkw",
  "archived_at": null,
  "auth": {
    "mcp_server_url": "https://example-server.modelcontextprotocol.io/sse",
    "type": "static_bearer"
  },
  "created_at": "2026-03-15T10:00:00Z",
  "metadata": {
    "environment": "production"
  },
  "type": "vault_credential",
  "updated_at": "2026-03-15T10:00:00Z",
  "vault_id": "vlt_011CZkZDLs7fYzm1hXNPeRjv",
  "display_name": "Example credential"
}
```

### Example (Claude Platform on AWS)

```bash
curl https://aws-external-anthropic.$AWS_REGION.api.aws/v1/vaults/$VAULT_ID/credentials/$CREDENTIAL_ID \
    -H 'Content-Type: application/json' \
    -H 'anthropic-version: 2026-10-21' \
    -H 'anthropic-beta: managed-agents-2026-04-01' \
    --aws-sigv4 "aws:amz:$AWS_REGION:aws-external-anthropic" \
    --user "$AWS_ACCESS_KEY_ID:$AWS_SECRET_ACCESS_KEY" \
    -H "x-amz-security-token: $AWS_SESSION_TOKEN" \
    -H "anthropic-workspace-id: $ANTHROPIC_AWS_WORKSPACE_ID" \
    -d '{
          "display_name": "Example credential",
          "metadata": {
            "environment": "production"
          }
        }'
```

### Example (Google Cloud, Anthropic managed)

```bash
curl https://claude.googleapis.com/v1/projects/$ANTHROPIC_GOOGLE_CLOUD_PROJECT/locations/global/workspaces/$ANTHROPIC_GOOGLE_CLOUD_WORKSPACE_ID/invoke/v1/vaults/$VAULT_ID/credentials/$CREDENTIAL_ID \
    -H 'Content-Type: application/json' \
    -H 'anthropic-version: 2026-10-21' \
    -H 'anthropic-beta: managed-agents-2026-04-01' \
    -H "Authorization: Bearer $(gcloud auth application-default print-access-token)" \
    -d '{
          "display_name": "Example credential",
          "metadata": {
            "environment": "production"
          }
        }'
```

## Delete a Credential

**DELETE** `/v1/vaults/{vault_id}/credentials/{credential_id}`

Delete a Credential

### Path parameters

- `vault_id: string`

  Identifier of the vault containing the credential.

- `credential_id: string`

  Unique identifier of the credential to delete.

### Headers

- `"anthropic-version": optional string`

  The version of the Claude API you want to use.

  Read more about versioning and our version history [here](https://platform.claude.com/docs/en/api/versioning?sdk=http).

- `"anthropic-beta": optional array of AnthropicBeta`

  This endpoint is in beta: requests must send `managed-agents-2026-04-01` in this header.

  - `string`

  - `"computer-use-2024-10-22"`

  - `"computer-use-2025-01-24"`

  - `"output-128k-2025-02-19"`

  - `"mcp-client-2025-04-04"`

  - `"mcp-client-2025-11-20"`

  - `"dev-full-thinking-2025-05-14"`

  - `"interleaved-thinking-2025-05-14"`

  - `"code-execution-2025-05-22"`

  - `"context-1m-2025-08-07"`

  - `"context-management-2025-06-27"`

  - `"model-context-window-exceeded-2025-08-26"`

  - `"fast-mode-2026-02-01"`

  - `"output-300k-2026-03-24"`

  - `"user-profiles-2026-03-24"`

  - `"user-profiles-2026-08-18"`

  - `"user-profiles-2026-09-04"`

  - `"advisor-tool-2026-03-01"`

  - `"managed-agents-2026-04-01"`

  - `"dreaming-2026-04-21"`

  - `"thinking-token-count-2026-05-13"`

  - `"server-side-fallback-2026-06-01"`

  - `"server-side-fallback-2026-07-01"`

  - `"fallback-credit-2026-06-01"`

  - `"fallback-credit-2026-07-01"`

  - `"agent-memory-2026-07-22"`

  - `"mid-conversation-tool-changes-2026-07-01"`

  - `"compact-2026-01-12"`

  - `"computer-use-2025-11-24"`

  - `"mcp-tunnels-2026-06-22"`

  - `"structured-outputs-2025-11-13"`

  - `"task-budgets-2026-03-13"`

  - `"thinking-display-updates-2026-08-18"`

  - `"mid-conversation-output-config-2026-07-01"`

  - `"thinking-binding-controls-2026-08-01"`

  - `"mid-conversation-system-clear-at-2026-08-21"`

  - `"compact-2026-09-04"`

  - `"inline-tools-2026-09-15"`

  - `"mcp-client-2026-09-15"`

  - `"ce-plugins-2026-09-01"`

  - `"spend-limit-reads-2026-09-26"`

  - `"telemetry-destinations-2026-08-11"`

  - `"webhooks-2026-10-07"`

  - `"admin-user-sign-out-2026-10-08"`

  - `"message-threads-2026-08-12"`

  - `"analytics-usage-cost-2026-08-24"`

  - `"experimental-claude-tag-2026-10-21"`

  - `"admin-ip-allowlist-2026-10-22"`

  - `"ce-claude-code-managed-settings-2026-10-06"`

  - `"ce-connectors-2026-09-16"`

  - `"ce-project-tags-2026-10-09"`

  - `"efs-2026-10-01"`

  - `"google-managed-data-controls-2026-09-01"`

  - `"mcp-client-2026-11-21"`

  - `"platform-efs-attestation-2026-11-05"`

  - `"resumption-2026-10-08"`

  - `"thinking-display-titles-2026-12-01"`

  - `"user-profiles-billing-2026-10-01"`

- `"anthropic-workspace-id": optional string`

  Optional header to select the Workspace for this request. The value is a Workspace ID (for example, `wrkspc_011CZkZaBF1tNoB5wlCeusgy`).

  Only needed for credentials that can act on more than one Workspace. A credential that belongs to a specific Workspace may omit it; if sent, it must match that Workspace.

### Returns

- `BetaManagedAgentsDeletedCredential object`

  Confirmation of a deleted credential.

  - `type: "vault_credential_deleted"`

  - `vault_credential_id: string`

    The unique ID of the deleted credential (`vcrd_...`).

  - `id: string`

    **Deprecated**: Use `vault_credential_id` instead; `id` always has the same value.

    The unique ID of the deleted credential (`vcrd_...`).

### Example

```bash
curl https://api.anthropic.com/v1/vaults/$VAULT_ID/credentials/$CREDENTIAL_ID \
    -X DELETE \
    -H 'anthropic-version: 2026-10-21' \
    -H 'anthropic-beta: managed-agents-2026-04-01' \
    -H "Authorization: Bearer $ANTHROPIC_API_KEY"
```

#### Response (200)

```json
{
  "id": "vcrd_011CZkZEMt8gZan2iYPQfSkw",
  "type": "vault_credential_deleted",
  "vault_credential_id": "vcrd_011CZkZEMt8gZan2iYPQfSkw"
}
```

### Example (Claude Platform on AWS)

```bash
curl https://aws-external-anthropic.$AWS_REGION.api.aws/v1/vaults/$VAULT_ID/credentials/$CREDENTIAL_ID \
    -X DELETE \
    -H 'anthropic-version: 2026-10-21' \
    -H 'anthropic-beta: managed-agents-2026-04-01' \
    --aws-sigv4 "aws:amz:$AWS_REGION:aws-external-anthropic" \
    --user "$AWS_ACCESS_KEY_ID:$AWS_SECRET_ACCESS_KEY" \
    -H "x-amz-security-token: $AWS_SESSION_TOKEN" \
    -H "anthropic-workspace-id: $ANTHROPIC_AWS_WORKSPACE_ID"
```

### Example (Google Cloud, Anthropic managed)

```bash
curl https://claude.googleapis.com/v1/projects/$ANTHROPIC_GOOGLE_CLOUD_PROJECT/locations/global/workspaces/$ANTHROPIC_GOOGLE_CLOUD_WORKSPACE_ID/invoke/v1/vaults/$VAULT_ID/credentials/$CREDENTIAL_ID \
    -X DELETE \
    -H 'anthropic-version: 2026-10-21' \
    -H 'anthropic-beta: managed-agents-2026-04-01' \
    -H "Authorization: Bearer $(gcloud auth application-default print-access-token)"
```

## Archive a Credential

**POST** `/v1/vaults/{vault_id}/credentials/{credential_id}/archive`

Archive a Credential

### Path parameters

- `vault_id: string`

  Identifier of the vault containing the credential.

- `credential_id: string`

  Unique identifier of the credential to archive.

### Headers

- `"anthropic-version": optional string`

  The version of the Claude API you want to use.

  Read more about versioning and our version history [here](https://platform.claude.com/docs/en/api/versioning?sdk=http).

- `"anthropic-beta": optional array of AnthropicBeta`

  This endpoint is in beta: requests must send `managed-agents-2026-04-01` in this header.

  - `string`

  - `"computer-use-2024-10-22"`

  - `"computer-use-2025-01-24"`

  - `"output-128k-2025-02-19"`

  - `"mcp-client-2025-04-04"`

  - `"mcp-client-2025-11-20"`

  - `"dev-full-thinking-2025-05-14"`

  - `"interleaved-thinking-2025-05-14"`

  - `"code-execution-2025-05-22"`

  - `"context-1m-2025-08-07"`

  - `"context-management-2025-06-27"`

  - `"model-context-window-exceeded-2025-08-26"`

  - `"fast-mode-2026-02-01"`

  - `"output-300k-2026-03-24"`

  - `"user-profiles-2026-03-24"`

  - `"user-profiles-2026-08-18"`

  - `"user-profiles-2026-09-04"`

  - `"advisor-tool-2026-03-01"`

  - `"managed-agents-2026-04-01"`

  - `"dreaming-2026-04-21"`

  - `"thinking-token-count-2026-05-13"`

  - `"server-side-fallback-2026-06-01"`

  - `"server-side-fallback-2026-07-01"`

  - `"fallback-credit-2026-06-01"`

  - `"fallback-credit-2026-07-01"`

  - `"agent-memory-2026-07-22"`

  - `"mid-conversation-tool-changes-2026-07-01"`

  - `"compact-2026-01-12"`

  - `"computer-use-2025-11-24"`

  - `"mcp-tunnels-2026-06-22"`

  - `"structured-outputs-2025-11-13"`

  - `"task-budgets-2026-03-13"`

  - `"thinking-display-updates-2026-08-18"`

  - `"mid-conversation-output-config-2026-07-01"`

  - `"thinking-binding-controls-2026-08-01"`

  - `"mid-conversation-system-clear-at-2026-08-21"`

  - `"compact-2026-09-04"`

  - `"inline-tools-2026-09-15"`

  - `"mcp-client-2026-09-15"`

  - `"ce-plugins-2026-09-01"`

  - `"spend-limit-reads-2026-09-26"`

  - `"telemetry-destinations-2026-08-11"`

  - `"webhooks-2026-10-07"`

  - `"admin-user-sign-out-2026-10-08"`

  - `"message-threads-2026-08-12"`

  - `"analytics-usage-cost-2026-08-24"`

  - `"experimental-claude-tag-2026-10-21"`

  - `"admin-ip-allowlist-2026-10-22"`

  - `"ce-claude-code-managed-settings-2026-10-06"`

  - `"ce-connectors-2026-09-16"`

  - `"ce-project-tags-2026-10-09"`

  - `"efs-2026-10-01"`

  - `"google-managed-data-controls-2026-09-01"`

  - `"mcp-client-2026-11-21"`

  - `"platform-efs-attestation-2026-11-05"`

  - `"resumption-2026-10-08"`

  - `"thinking-display-titles-2026-12-01"`

  - `"user-profiles-billing-2026-10-01"`

- `"anthropic-workspace-id": optional string`

  Optional header to select the Workspace for this request. The value is a Workspace ID (for example, `wrkspc_011CZkZaBF1tNoB5wlCeusgy`).

  Only needed for credentials that can act on more than one Workspace. A credential that belongs to a specific Workspace may omit it; if sent, it must match that Workspace.

### Returns

- `BetaManagedAgentsCredential object`

  A credential stored in a vault. Sensitive fields are never returned in responses.

  - `type: "vault_credential"`

  - `id: string`

    The unique ID of the credential (`vcrd_...`).

  - `archived_at: string or null`

    When the credential was archived. Null if not archived.

    format: date-time

  - `auth: BetaManagedAgentsMCPOAuthAuthResponse or BetaManagedAgentsStaticBearerAuthResponse or BetaManagedAgentsEnvironmentVariableAuthResponse`

    Authentication configuration for this credential.

    - `BetaManagedAgentsMCPOAuthAuthResponse object`

      OAuth credential details for an MCP server.

      - `type: "mcp_oauth"`

      - `mcp_server_url: string`

        URL of the MCP server this credential authenticates against.

      - `expires_at: optional string or null`

        When the credential's access token expires, in RFC 3339. Absent if the expiry isn't known.

        format: date-time

      - `refresh: optional BetaManagedAgentsMCPOAuthRefreshResponse or null`

        Refresh token configuration, if the credential supports token refresh.

        - `client_id: string`

          The OAuth client ID used when refreshing the access token.

        - `token_endpoint: string`

          Token endpoint URL used to refresh the access token.

        - `token_endpoint_auth: BetaManagedAgentsTokenEndpointAuthNoneResponse or BetaManagedAgentsTokenEndpointAuthBasicResponse or BetaManagedAgentsTokenEndpointAuthPostResponse`

          - `BetaManagedAgentsTokenEndpointAuthNoneResponse object`

            Token endpoint requires no client authentication.

            - `type: "none"`

          - `BetaManagedAgentsTokenEndpointAuthBasicResponse object`

            Token endpoint uses HTTP Basic authentication with client credentials.

            - `type: "client_secret_basic"`

          - `BetaManagedAgentsTokenEndpointAuthPostResponse object`

            Token endpoint uses POST body authentication with client credentials.

            - `type: "client_secret_post"`

        - `resource: optional string or null`

          OAuth resource indicator.

        - `scope: optional string or null`

          OAuth scope for the refresh request.

    - `BetaManagedAgentsStaticBearerAuthResponse object`

      Static bearer token credential details for an MCP server.

      - `type: "static_bearer"`

      - `mcp_server_url: string`

        URL of the MCP server this credential authenticates against.

    - `BetaManagedAgentsEnvironmentVariableAuthResponse object`

      Environment variable credential details. The secret value is never returned.

      - `type: "environment_variable"`

      - `injection_location: BetaManagedAgentsInjectionLocationResponse`

        Where in the outbound request the secret value is substituted.

        - `body: boolean`

          Whether the placeholder is substituted in the request body.

        - `header: boolean`

          Whether the placeholder is substituted in request header values.

      - `networking: BetaManagedAgentsUnrestrictedCredentialNetworkingResponse or BetaManagedAgentsLimitedCredentialNetworkingResponse`

        Outbound hosts the secret value is substituted on.

        - `BetaManagedAgentsUnrestrictedCredentialNetworkingResponse object`

          The secret is substituted on any host the session's Environment network policy permits egress to.

          - `type: "unrestricted"`

        - `BetaManagedAgentsLimitedCredentialNetworkingResponse object`

          The secret is substituted only on requests to the listed hosts.

          - `type: "limited"`

          - `allowed_hosts: array of string`

            The destination hosts of the outbound requests that the credential's secret is substituted into.

            An entry matches the request host exactly. An entry such as `*.example.com` matches any subdomain of `example.com` but not `example.com` itself.

      - `secret_name: string`

        Name of the environment variable.

  - `created_at: string`

    A timestamp in RFC 3339 format

    format: date-time

  - `metadata: map[string]`

    Arbitrary key-value metadata attached to the credential.

  - `updated_at: string`

    A timestamp in RFC 3339 format

    format: date-time

  - `vault_id: string`

    Identifier of the vault this credential belongs to.

  - `display_name: optional string or null`

    Human-readable name for the credential.

### Example

```bash
curl https://api.anthropic.com/v1/vaults/$VAULT_ID/credentials/$CREDENTIAL_ID/archive \
    -X POST \
    -H 'Content-Length: 0' \
    -H 'anthropic-version: 2026-10-21' \
    -H 'anthropic-beta: managed-agents-2026-04-01' \
    -H "Authorization: Bearer $ANTHROPIC_API_KEY"
```

#### Response (200)

```json
{
  "id": "vcrd_011CZkZEMt8gZan2iYPQfSkw",
  "archived_at": null,
  "auth": {
    "mcp_server_url": "https://example-server.modelcontextprotocol.io/sse",
    "type": "static_bearer"
  },
  "created_at": "2026-03-15T10:00:00Z",
  "metadata": {
    "environment": "production"
  },
  "type": "vault_credential",
  "updated_at": "2026-03-15T10:00:00Z",
  "vault_id": "vlt_011CZkZDLs7fYzm1hXNPeRjv",
  "display_name": "Example credential"
}
```

### Example (Claude Platform on AWS)

```bash
curl https://aws-external-anthropic.$AWS_REGION.api.aws/v1/vaults/$VAULT_ID/credentials/$CREDENTIAL_ID/archive \
    -X POST \
    -H 'anthropic-version: 2026-10-21' \
    -H 'anthropic-beta: managed-agents-2026-04-01' \
    --aws-sigv4 "aws:amz:$AWS_REGION:aws-external-anthropic" \
    --user "$AWS_ACCESS_KEY_ID:$AWS_SECRET_ACCESS_KEY" \
    -H "x-amz-security-token: $AWS_SESSION_TOKEN" \
    -H "anthropic-workspace-id: $ANTHROPIC_AWS_WORKSPACE_ID"
```

### Example (Google Cloud, Anthropic managed)

```bash
curl https://claude.googleapis.com/v1/projects/$ANTHROPIC_GOOGLE_CLOUD_PROJECT/locations/global/workspaces/$ANTHROPIC_GOOGLE_CLOUD_WORKSPACE_ID/invoke/v1/vaults/$VAULT_ID/credentials/$CREDENTIAL_ID/archive \
    -X POST \
    -H 'Content-Length: 0' \
    -H 'anthropic-version: 2026-10-21' \
    -H 'anthropic-beta: managed-agents-2026-04-01' \
    -H "Authorization: Bearer $(gcloud auth application-default print-access-token)"
```

## Validate an MCP OAuth Credential

**POST** `/v1/vaults/{vault_id}/credentials/{credential_id}/mcp_oauth_validate`

Validate an MCP OAuth Credential

### Path parameters

- `vault_id: string`

  Identifier of the vault containing the credential.

- `credential_id: string`

  Unique identifier of the credential to validate.

### Headers

- `"anthropic-version": optional string`

  The version of the Claude API you want to use.

  Read more about versioning and our version history [here](https://platform.claude.com/docs/en/api/versioning?sdk=http).

- `"anthropic-beta": optional array of AnthropicBeta`

  This endpoint is in beta: requests must send `managed-agents-2026-04-01` in this header.

  - `string`

  - `"computer-use-2024-10-22"`

  - `"computer-use-2025-01-24"`

  - `"output-128k-2025-02-19"`

  - `"mcp-client-2025-04-04"`

  - `"mcp-client-2025-11-20"`

  - `"dev-full-thinking-2025-05-14"`

  - `"interleaved-thinking-2025-05-14"`

  - `"code-execution-2025-05-22"`

  - `"context-1m-2025-08-07"`

  - `"context-management-2025-06-27"`

  - `"model-context-window-exceeded-2025-08-26"`

  - `"fast-mode-2026-02-01"`

  - `"output-300k-2026-03-24"`

  - `"user-profiles-2026-03-24"`

  - `"user-profiles-2026-08-18"`

  - `"user-profiles-2026-09-04"`

  - `"advisor-tool-2026-03-01"`

  - `"managed-agents-2026-04-01"`

  - `"dreaming-2026-04-21"`

  - `"thinking-token-count-2026-05-13"`

  - `"server-side-fallback-2026-06-01"`

  - `"server-side-fallback-2026-07-01"`

  - `"fallback-credit-2026-06-01"`

  - `"fallback-credit-2026-07-01"`

  - `"agent-memory-2026-07-22"`

  - `"mid-conversation-tool-changes-2026-07-01"`

  - `"compact-2026-01-12"`

  - `"computer-use-2025-11-24"`

  - `"mcp-tunnels-2026-06-22"`

  - `"structured-outputs-2025-11-13"`

  - `"task-budgets-2026-03-13"`

  - `"thinking-display-updates-2026-08-18"`

  - `"mid-conversation-output-config-2026-07-01"`

  - `"thinking-binding-controls-2026-08-01"`

  - `"mid-conversation-system-clear-at-2026-08-21"`

  - `"compact-2026-09-04"`

  - `"inline-tools-2026-09-15"`

  - `"mcp-client-2026-09-15"`

  - `"ce-plugins-2026-09-01"`

  - `"spend-limit-reads-2026-09-26"`

  - `"telemetry-destinations-2026-08-11"`

  - `"webhooks-2026-10-07"`

  - `"admin-user-sign-out-2026-10-08"`

  - `"message-threads-2026-08-12"`

  - `"analytics-usage-cost-2026-08-24"`

  - `"experimental-claude-tag-2026-10-21"`

  - `"admin-ip-allowlist-2026-10-22"`

  - `"ce-claude-code-managed-settings-2026-10-06"`

  - `"ce-connectors-2026-09-16"`

  - `"ce-project-tags-2026-10-09"`

  - `"efs-2026-10-01"`

  - `"google-managed-data-controls-2026-09-01"`

  - `"mcp-client-2026-11-21"`

  - `"platform-efs-attestation-2026-11-05"`

  - `"resumption-2026-10-08"`

  - `"thinking-display-titles-2026-12-01"`

  - `"user-profiles-billing-2026-10-01"`

- `"anthropic-workspace-id": optional string`

  Optional header to select the Workspace for this request. The value is a Workspace ID (for example, `wrkspc_011CZkZaBF1tNoB5wlCeusgy`).

  Only needed for credentials that can act on more than one Workspace. A credential that belongs to a specific Workspace may omit it; if sent, it must match that Workspace.

### Returns

- `BetaManagedAgentsCredentialValidation object`

  Result of live-probing a credential against its configured MCP server.

  - `type: "vault_credential_validation"`

  - `credential_id: string`

    Unique identifier of the credential that was validated.

  - `has_refresh_token: boolean`

    Whether the credential has a refresh token configured.

  - `mcp_probe: BetaManagedAgentsMCPProbe or null`

    Details of the MCP probe step that failed, or `null` if the probe succeeded or there was no access token to test.

    - `http_response: BetaManagedAgentsRefreshHTTPResponse or null`

      The HTTP error response from the MCP server, or `null` if the MCP server didn't return one for the failing step, for example after a timeout or a DNS or TLS failure.

      - `body: string`

        Response body. May be truncated and has sensitive values scrubbed.

      - `body_truncated: boolean`

        Whether `body` was truncated.

      - `content_type: string`

        Value of the `Content-Type` response header.

      - `status_code: number`

        HTTP status code.

        format: int32

    - `method: string`

      The MCP method that failed (for example `initialize` or `tools/list`).

  - `refresh: BetaManagedAgentsRefreshObject or null`

    Details of the refresh-token exchange attempted on a 401. Null when no refresh was attempted.

    - `http_response: BetaManagedAgentsRefreshHTTPResponse or null`

      The captured HTTP error response from the token endpoint. Populated only when `status` is `failed`.

    - `status: "succeeded" or "failed" or "connect_error" or "no_refresh_token"`

      Outcome of the refresh attempt.

      - `"succeeded"`

        The token endpoint returned a new access token.

      - `"failed"`

        The token endpoint returned an error response. See `http_response` for detail.

      - `"connect_error"`

        The token endpoint could not be reached (DNS, TLS, or connection error).

      - `"no_refresh_token"`

        No refresh token is stored for the credential, so no exchange was attempted.

  - `status: BetaManagedAgentsCredentialValidationStatus`

    Overall verdict of the validation probe.

    - `"valid"`

      The credential successfully authenticated against its MCP server.

    - `"invalid"`

      The probe reached the MCP server and the server rejected the credential, or no access token is stored. A refresh, if one was tried, didn't recover it. Usually the end user needs to authorize again.

    - `"unknown"`

      The probe couldn't tell whether the credential works, for example because of a network error or because a refresh succeeded but the new access token wasn't tested. Validate the credential again to find out.

  - `validated_at: string`

    When the validation probe was performed.

    format: date-time

  - `vault_id: string`

    Identifier of the vault containing the credential.

### Example

```bash
curl https://api.anthropic.com/v1/vaults/$VAULT_ID/credentials/$CREDENTIAL_ID/mcp_oauth_validate \
    -X POST \
    -H 'Content-Length: 0' \
    -H 'anthropic-version: 2026-10-21' \
    -H 'anthropic-beta: managed-agents-2026-04-01' \
    -H "Authorization: Bearer $ANTHROPIC_API_KEY"
```

#### Response (200)

```json
{
  "credential_id": "vcrd_011CZkZEMt8gZan2iYPQfSkw",
  "has_refresh_token": true,
  "mcp_probe": null,
  "refresh": null,
  "status": "valid",
  "type": "vault_credential_validation",
  "validated_at": "2026-03-15T10:00:00Z",
  "vault_id": "vlt_011CZkZDLs7fYzm1hXNPeRjv"
}
```

### Example (Claude Platform on AWS)

```bash
curl https://aws-external-anthropic.$AWS_REGION.api.aws/v1/vaults/$VAULT_ID/credentials/$CREDENTIAL_ID/mcp_oauth_validate \
    -X POST \
    -H 'anthropic-version: 2026-10-21' \
    -H 'anthropic-beta: managed-agents-2026-04-01' \
    --aws-sigv4 "aws:amz:$AWS_REGION:aws-external-anthropic" \
    --user "$AWS_ACCESS_KEY_ID:$AWS_SECRET_ACCESS_KEY" \
    -H "x-amz-security-token: $AWS_SESSION_TOKEN" \
    -H "anthropic-workspace-id: $ANTHROPIC_AWS_WORKSPACE_ID"
```

### Example (Google Cloud, Anthropic managed)

```bash
curl https://claude.googleapis.com/v1/projects/$ANTHROPIC_GOOGLE_CLOUD_PROJECT/locations/global/workspaces/$ANTHROPIC_GOOGLE_CLOUD_WORKSPACE_ID/invoke/v1/vaults/$VAULT_ID/credentials/$CREDENTIAL_ID/mcp_oauth_validate \
    -X POST \
    -H 'Content-Length: 0' \
    -H 'anthropic-version: 2026-10-21' \
    -H 'anthropic-beta: managed-agents-2026-04-01' \
    -H "Authorization: Bearer $(gcloud auth application-default print-access-token)"
```

## Domain types

### Beta Managed Agents Credential

- `BetaManagedAgentsCredential object`

  A credential stored in a vault. Sensitive fields are never returned in responses.

  - `type: "vault_credential"`

  - `id: string`

    The unique ID of the credential (`vcrd_...`).

  - `archived_at: string or null`

    When the credential was archived. Null if not archived.

    format: date-time

  - `auth: BetaManagedAgentsMCPOAuthAuthResponse or BetaManagedAgentsStaticBearerAuthResponse or BetaManagedAgentsEnvironmentVariableAuthResponse`

    Authentication configuration for this credential.

    - `BetaManagedAgentsMCPOAuthAuthResponse object`

      OAuth credential details for an MCP server.

      - `type: "mcp_oauth"`

      - `mcp_server_url: string`

        URL of the MCP server this credential authenticates against.

      - `expires_at: optional string or null`

        When the credential's access token expires, in RFC 3339. Absent if the expiry isn't known.

        format: date-time

      - `refresh: optional BetaManagedAgentsMCPOAuthRefreshResponse or null`

        Refresh token configuration, if the credential supports token refresh.

        - `client_id: string`

          The OAuth client ID used when refreshing the access token.

        - `token_endpoint: string`

          Token endpoint URL used to refresh the access token.

        - `token_endpoint_auth: BetaManagedAgentsTokenEndpointAuthNoneResponse or BetaManagedAgentsTokenEndpointAuthBasicResponse or BetaManagedAgentsTokenEndpointAuthPostResponse`

          - `BetaManagedAgentsTokenEndpointAuthNoneResponse object`

            Token endpoint requires no client authentication.

            - `type: "none"`

          - `BetaManagedAgentsTokenEndpointAuthBasicResponse object`

            Token endpoint uses HTTP Basic authentication with client credentials.

            - `type: "client_secret_basic"`

          - `BetaManagedAgentsTokenEndpointAuthPostResponse object`

            Token endpoint uses POST body authentication with client credentials.

            - `type: "client_secret_post"`

        - `resource: optional string or null`

          OAuth resource indicator.

        - `scope: optional string or null`

          OAuth scope for the refresh request.

    - `BetaManagedAgentsStaticBearerAuthResponse object`

      Static bearer token credential details for an MCP server.

      - `type: "static_bearer"`

      - `mcp_server_url: string`

        URL of the MCP server this credential authenticates against.

    - `BetaManagedAgentsEnvironmentVariableAuthResponse object`

      Environment variable credential details. The secret value is never returned.

      - `type: "environment_variable"`

      - `injection_location: BetaManagedAgentsInjectionLocationResponse`

        Where in the outbound request the secret value is substituted.

        - `body: boolean`

          Whether the placeholder is substituted in the request body.

        - `header: boolean`

          Whether the placeholder is substituted in request header values.

      - `networking: BetaManagedAgentsUnrestrictedCredentialNetworkingResponse or BetaManagedAgentsLimitedCredentialNetworkingResponse`

        Outbound hosts the secret value is substituted on.

        - `BetaManagedAgentsUnrestrictedCredentialNetworkingResponse object`

          The secret is substituted on any host the session's Environment network policy permits egress to.

          - `type: "unrestricted"`

        - `BetaManagedAgentsLimitedCredentialNetworkingResponse object`

          The secret is substituted only on requests to the listed hosts.

          - `type: "limited"`

          - `allowed_hosts: array of string`

            The destination hosts of the outbound requests that the credential's secret is substituted into.

            An entry matches the request host exactly. An entry such as `*.example.com` matches any subdomain of `example.com` but not `example.com` itself.

      - `secret_name: string`

        Name of the environment variable.

  - `created_at: string`

    A timestamp in RFC 3339 format

    format: date-time

  - `metadata: map[string]`

    Arbitrary key-value metadata attached to the credential.

  - `updated_at: string`

    A timestamp in RFC 3339 format

    format: date-time

  - `vault_id: string`

    Identifier of the vault this credential belongs to.

  - `display_name: optional string or null`

    Human-readable name for the credential.

### Beta Managed Agents Credential Networking Params

- `BetaManagedAgentsCredentialNetworkingParams = BetaManagedAgentsUnrestrictedCredentialNetworkingParams or BetaManagedAgentsLimitedCredentialNetworkingParams`

  - `BetaManagedAgentsUnrestrictedCredentialNetworkingParams object`

    Substitute the secret on any host the session's Environment network policy permits egress to. The Environment's network policy is the only boundary on where the secret can reach.

    - `type: "unrestricted"`

  - `BetaManagedAgentsLimitedCredentialNetworkingParams object`

    Substitute the secret only on requests to the listed hosts.

    - `type: "limited"`

    - `allowed_hosts: array of string`

      The destination hosts of the outbound requests that the credential's secret is substituted into.

      Each entry is a bare hostname (`api.example.com`), an IPv4 address (`192.0.2.1`), or a `*.` wildcard (`*.example.com`). URLs, ports, paths, and IPv6 addresses aren't accepted. The list can have up to 16 entries.

### Beta Managed Agents Credential Validation

- `BetaManagedAgentsCredentialValidation object`

  Result of live-probing a credential against its configured MCP server.

  - `type: "vault_credential_validation"`

  - `credential_id: string`

    Unique identifier of the credential that was validated.

  - `has_refresh_token: boolean`

    Whether the credential has a refresh token configured.

  - `mcp_probe: BetaManagedAgentsMCPProbe or null`

    Details of the MCP probe step that failed, or `null` if the probe succeeded or there was no access token to test.

    - `http_response: BetaManagedAgentsRefreshHTTPResponse or null`

      The HTTP error response from the MCP server, or `null` if the MCP server didn't return one for the failing step, for example after a timeout or a DNS or TLS failure.

      - `body: string`

        Response body. May be truncated and has sensitive values scrubbed.

      - `body_truncated: boolean`

        Whether `body` was truncated.

      - `content_type: string`

        Value of the `Content-Type` response header.

      - `status_code: number`

        HTTP status code.

        format: int32

    - `method: string`

      The MCP method that failed (for example `initialize` or `tools/list`).

  - `refresh: BetaManagedAgentsRefreshObject or null`

    Details of the refresh-token exchange attempted on a 401. Null when no refresh was attempted.

    - `http_response: BetaManagedAgentsRefreshHTTPResponse or null`

      The captured HTTP error response from the token endpoint. Populated only when `status` is `failed`.

    - `status: "succeeded" or "failed" or "connect_error" or "no_refresh_token"`

      Outcome of the refresh attempt.

      - `"succeeded"`

        The token endpoint returned a new access token.

      - `"failed"`

        The token endpoint returned an error response. See `http_response` for detail.

      - `"connect_error"`

        The token endpoint could not be reached (DNS, TLS, or connection error).

      - `"no_refresh_token"`

        No refresh token is stored for the credential, so no exchange was attempted.

  - `status: BetaManagedAgentsCredentialValidationStatus`

    Overall verdict of the validation probe.

    - `"valid"`

      The credential successfully authenticated against its MCP server.

    - `"invalid"`

      The probe reached the MCP server and the server rejected the credential, or no access token is stored. A refresh, if one was tried, didn't recover it. Usually the end user needs to authorize again.

    - `"unknown"`

      The probe couldn't tell whether the credential works, for example because of a network error or because a refresh succeeded but the new access token wasn't tested. Validate the credential again to find out.

  - `validated_at: string`

    When the validation probe was performed.

    format: date-time

  - `vault_id: string`

    Identifier of the vault containing the credential.

### Beta Managed Agents Credential Validation Status

- `BetaManagedAgentsCredentialValidationStatus = "valid" or "invalid" or "unknown"`

  Overall verdict of a credential validation probe.

  - `"valid"`

    The credential successfully authenticated against its MCP server.

  - `"invalid"`

    The probe reached the MCP server and the server rejected the credential, or no access token is stored. A refresh, if one was tried, didn't recover it. Usually the end user needs to authorize again.

  - `"unknown"`

    The probe couldn't tell whether the credential works, for example because of a network error or because a refresh succeeded but the new access token wasn't tested. Validate the credential again to find out.

### Beta Managed Agents Deleted Credential

- `BetaManagedAgentsDeletedCredential object`

  Confirmation of a deleted credential.

  - `type: "vault_credential_deleted"`

  - `vault_credential_id: string`

    The unique ID of the deleted credential (`vcrd_...`).

  - `id: string`

    **Deprecated**: Use `vault_credential_id` instead; `id` always has the same value.

    The unique ID of the deleted credential (`vcrd_...`).

### Beta Managed Agents Environment Variable Auth Response

- `BetaManagedAgentsEnvironmentVariableAuthResponse object`

  Environment variable credential details. The secret value is never returned.

  - `type: "environment_variable"`

  - `injection_location: BetaManagedAgentsInjectionLocationResponse`

    Where in the outbound request the secret value is substituted.

    - `body: boolean`

      Whether the placeholder is substituted in the request body.

    - `header: boolean`

      Whether the placeholder is substituted in request header values.

  - `networking: BetaManagedAgentsUnrestrictedCredentialNetworkingResponse or BetaManagedAgentsLimitedCredentialNetworkingResponse`

    Outbound hosts the secret value is substituted on.

    - `BetaManagedAgentsUnrestrictedCredentialNetworkingResponse object`

      The secret is substituted on any host the session's Environment network policy permits egress to.

      - `type: "unrestricted"`

    - `BetaManagedAgentsLimitedCredentialNetworkingResponse object`

      The secret is substituted only on requests to the listed hosts.

      - `type: "limited"`

      - `allowed_hosts: array of string`

        The destination hosts of the outbound requests that the credential's secret is substituted into.

        An entry matches the request host exactly. An entry such as `*.example.com` matches any subdomain of `example.com` but not `example.com` itself.

  - `secret_name: string`

    Name of the environment variable.

### Beta Managed Agents Environment Variable Create Params

- `BetaManagedAgentsEnvironmentVariableCreateParams object`

  Parameters for creating an environment variable credential.

  - `type: "environment_variable"`

  - `networking: BetaManagedAgentsCredentialNetworkingParams`

    Outbound hosts the secret value is substituted on.

    - `BetaManagedAgentsUnrestrictedCredentialNetworkingParams object`

      Substitute the secret on any host the session's Environment network policy permits egress to. The Environment's network policy is the only boundary on where the secret can reach.

      - `type: "unrestricted"`

    - `BetaManagedAgentsLimitedCredentialNetworkingParams object`

      Substitute the secret only on requests to the listed hosts.

      - `type: "limited"`

      - `allowed_hosts: array of string`

        The destination hosts of the outbound requests that the credential's secret is substituted into.

        Each entry is a bare hostname (`api.example.com`), an IPv4 address (`192.0.2.1`), or a `*.` wildcard (`*.example.com`). URLs, ports, paths, and IPv6 addresses aren't accepted. The list can have up to 16 entries.

  - `secret_name: string`

    Name of the environment variable. Immutable after create.

    minLength: 1, maxLength: 255, pattern: ^[A-Z_][A-Z0-9_]*$

  - `secret_value: string`

    The secret to substitute into the agent's outbound requests. It's write-only and never returned in responses.

    minLength: 1, maxLength: 4096, pattern: ^[^\x00-\x1f\x7f]*$

  - `injection_location: optional BetaManagedAgentsInjectionLocationParams`

    Where in the outbound request the secret value may be substituted.

    - `body: optional boolean`

      Substitute when the placeholder appears in the request body.

    - `header: optional boolean`

      Substitute when the placeholder appears in a request header value.

### Beta Managed Agents Environment Variable Update Params

- `BetaManagedAgentsEnvironmentVariableUpdateParams object`

  Parameters for updating an environment variable credential. `secret_name` is immutable.

  - `type: "environment_variable"`

  - `injection_location: optional BetaManagedAgentsInjectionLocationUpdateParams`

    Updated injection location.

    - `body: optional boolean`

      Substitute when the placeholder appears in the request body.

    - `header: optional boolean`

      Substitute when the placeholder appears in a request header value.

  - `networking: optional BetaManagedAgentsCredentialNetworkingParams or null`

    The new networking scope, which replaces the stored one as a whole.

    - `BetaManagedAgentsUnrestrictedCredentialNetworkingParams object`

      Substitute the secret on any host the session's Environment network policy permits egress to. The Environment's network policy is the only boundary on where the secret can reach.

      - `type: "unrestricted"`

    - `BetaManagedAgentsLimitedCredentialNetworkingParams object`

      Substitute the secret only on requests to the listed hosts.

      - `type: "limited"`

      - `allowed_hosts: array of string`

        The destination hosts of the outbound requests that the credential's secret is substituted into.

        Each entry is a bare hostname (`api.example.com`), an IPv4 address (`192.0.2.1`), or a `*.` wildcard (`*.example.com`). URLs, ports, paths, and IPv6 addresses aren't accepted. The list can have up to 16 entries.

  - `secret_value: optional string or null`

    The new secret value to replace the stored one.

    minLength: 1, maxLength: 4096, pattern: ^[^\x00-\x1f\x7f]*$

### Beta Managed Agents Injection Location Params

- `BetaManagedAgentsInjectionLocationParams object`

  Where in the outbound request the secret value may be substituted.

  - `body: optional boolean`

    Substitute when the placeholder appears in the request body.

  - `header: optional boolean`

    Substitute when the placeholder appears in a request header value.

### Beta Managed Agents Injection Location Response

- `BetaManagedAgentsInjectionLocationResponse object`

  Where in the outbound request the secret value is substituted.

  - `body: boolean`

    Whether the placeholder is substituted in the request body.

  - `header: boolean`

    Whether the placeholder is substituted in request header values.

### Beta Managed Agents Injection Location Update Params

- `BetaManagedAgentsInjectionLocationUpdateParams object`

  Changes which parts of an outbound request the secret is substituted into. A location you leave out keeps its current setting.

  After the change, at least one location must be enabled.

  See [Authenticate with vaults](https://platform.claude.com/docs/en/managed-agents/vaults?sdk=http#add-a-credential) to learn more about injection locations.

  - `body: optional boolean`

    Substitute when the placeholder appears in the request body.

  - `header: optional boolean`

    Substitute when the placeholder appears in a request header value.

### Beta Managed Agents Limited Credential Networking Params

- `BetaManagedAgentsLimitedCredentialNetworkingParams object`

  Substitute the secret only on requests to the listed hosts.

  - `type: "limited"`

  - `allowed_hosts: array of string`

    The destination hosts of the outbound requests that the credential's secret is substituted into.

    Each entry is a bare hostname (`api.example.com`), an IPv4 address (`192.0.2.1`), or a `*.` wildcard (`*.example.com`). URLs, ports, paths, and IPv6 addresses aren't accepted. The list can have up to 16 entries.

### Beta Managed Agents Limited Credential Networking Response

- `BetaManagedAgentsLimitedCredentialNetworkingResponse object`

  The secret is substituted only on requests to the listed hosts.

  - `type: "limited"`

  - `allowed_hosts: array of string`

    The destination hosts of the outbound requests that the credential's secret is substituted into.

    An entry matches the request host exactly. An entry such as `*.example.com` matches any subdomain of `example.com` but not `example.com` itself.

### Beta Managed Agents MCP OAuth Auth Response

- `BetaManagedAgentsMCPOAuthAuthResponse object`

  OAuth credential details for an MCP server.

  - `type: "mcp_oauth"`

  - `mcp_server_url: string`

    URL of the MCP server this credential authenticates against.

  - `expires_at: optional string or null`

    When the credential's access token expires, in RFC 3339. Absent if the expiry isn't known.

    format: date-time

  - `refresh: optional BetaManagedAgentsMCPOAuthRefreshResponse or null`

    Refresh token configuration, if the credential supports token refresh.

    - `client_id: string`

      The OAuth client ID used when refreshing the access token.

    - `token_endpoint: string`

      Token endpoint URL used to refresh the access token.

    - `token_endpoint_auth: BetaManagedAgentsTokenEndpointAuthNoneResponse or BetaManagedAgentsTokenEndpointAuthBasicResponse or BetaManagedAgentsTokenEndpointAuthPostResponse`

      - `BetaManagedAgentsTokenEndpointAuthNoneResponse object`

        Token endpoint requires no client authentication.

        - `type: "none"`

      - `BetaManagedAgentsTokenEndpointAuthBasicResponse object`

        Token endpoint uses HTTP Basic authentication with client credentials.

        - `type: "client_secret_basic"`

      - `BetaManagedAgentsTokenEndpointAuthPostResponse object`

        Token endpoint uses POST body authentication with client credentials.

        - `type: "client_secret_post"`

    - `resource: optional string or null`

      OAuth resource indicator.

    - `scope: optional string or null`

      OAuth scope for the refresh request.

### Beta Managed Agents MCP OAuth Create Params

- `BetaManagedAgentsMCPOAuthCreateParams object`

  Parameters for creating an MCP OAuth credential.

  - `type: "mcp_oauth"`

  - `access_token: string`

    The OAuth access token to send to the MCP server.

    minLength: 1, maxLength: 8192, pattern: ^[^\x00-\x1f\x7f]*$

  - `mcp_server_url: string`

    URL of the MCP server this credential authenticates against.

    minLength: 1, maxLength: 2047

  - `expires_at: optional string or null`

    When `access_token` expires, in RFC 3339.

    Must be in the future.

    format: date-time

  - `refresh: optional BetaManagedAgentsMCPOAuthRefreshParams or null`

    Refresh token configuration, if the credential supports token refresh.

    - `client_id: string`

      The OAuth client ID to use when refreshing the access token. It can't be changed after the credential is created.

      minLength: 1, maxLength: 1024

    - `refresh_token: string`

      The OAuth refresh token that the API uses to get a new access token when the current one expires.

      minLength: 1, maxLength: 8192

    - `token_endpoint: string`

      Token endpoint URL used to refresh the access token.

      minLength: 1, maxLength: 2047

    - `token_endpoint_auth: BetaManagedAgentsTokenEndpointAuthNoneParam or BetaManagedAgentsTokenEndpointAuthBasicParam or BetaManagedAgentsTokenEndpointAuthPostParam`

      - `BetaManagedAgentsTokenEndpointAuthNoneParam object`

        Token endpoint requires no client authentication.

        - `type: "none"`

      - `BetaManagedAgentsTokenEndpointAuthBasicParam object`

        Token endpoint uses HTTP Basic authentication with client credentials.

        - `type: "client_secret_basic"`

        - `client_secret: string`

          The OAuth client secret, sent to `token_endpoint` with HTTP Basic authentication.

          minLength: 1, maxLength: 512

      - `BetaManagedAgentsTokenEndpointAuthPostParam object`

        Token endpoint uses POST body authentication with client credentials.

        - `type: "client_secret_post"`

        - `client_secret: string`

          The OAuth client secret, sent to `token_endpoint` in the POST body.

          minLength: 1, maxLength: 512

    - `resource: optional string or null`

      OAuth resource indicator.

      minLength: 1, maxLength: 2047

    - `scope: optional string or null`

      OAuth scope for the refresh request.

      minLength: 1, maxLength: 8192

### Beta Managed Agents MCP OAuth Refresh Params

- `BetaManagedAgentsMCPOAuthRefreshParams object`

  OAuth refresh token parameters for creating a credential with refresh support.

  - `client_id: string`

    The OAuth client ID to use when refreshing the access token. It can't be changed after the credential is created.

    minLength: 1, maxLength: 1024

  - `refresh_token: string`

    The OAuth refresh token that the API uses to get a new access token when the current one expires.

    minLength: 1, maxLength: 8192

  - `token_endpoint: string`

    Token endpoint URL used to refresh the access token.

    minLength: 1, maxLength: 2047

  - `token_endpoint_auth: BetaManagedAgentsTokenEndpointAuthNoneParam or BetaManagedAgentsTokenEndpointAuthBasicParam or BetaManagedAgentsTokenEndpointAuthPostParam`

    - `BetaManagedAgentsTokenEndpointAuthNoneParam object`

      Token endpoint requires no client authentication.

      - `type: "none"`

    - `BetaManagedAgentsTokenEndpointAuthBasicParam object`

      Token endpoint uses HTTP Basic authentication with client credentials.

      - `type: "client_secret_basic"`

      - `client_secret: string`

        The OAuth client secret, sent to `token_endpoint` with HTTP Basic authentication.

        minLength: 1, maxLength: 512

    - `BetaManagedAgentsTokenEndpointAuthPostParam object`

      Token endpoint uses POST body authentication with client credentials.

      - `type: "client_secret_post"`

      - `client_secret: string`

        The OAuth client secret, sent to `token_endpoint` in the POST body.

        minLength: 1, maxLength: 512

  - `resource: optional string or null`

    OAuth resource indicator.

    minLength: 1, maxLength: 2047

  - `scope: optional string or null`

    OAuth scope for the refresh request.

    minLength: 1, maxLength: 8192

### Beta Managed Agents MCP OAuth Refresh Response

- `BetaManagedAgentsMCPOAuthRefreshResponse object`

  OAuth refresh token configuration returned in credential responses.

  - `client_id: string`

    The OAuth client ID used when refreshing the access token.

  - `token_endpoint: string`

    Token endpoint URL used to refresh the access token.

  - `token_endpoint_auth: BetaManagedAgentsTokenEndpointAuthNoneResponse or BetaManagedAgentsTokenEndpointAuthBasicResponse or BetaManagedAgentsTokenEndpointAuthPostResponse`

    - `BetaManagedAgentsTokenEndpointAuthNoneResponse object`

      Token endpoint requires no client authentication.

      - `type: "none"`

    - `BetaManagedAgentsTokenEndpointAuthBasicResponse object`

      Token endpoint uses HTTP Basic authentication with client credentials.

      - `type: "client_secret_basic"`

    - `BetaManagedAgentsTokenEndpointAuthPostResponse object`

      Token endpoint uses POST body authentication with client credentials.

      - `type: "client_secret_post"`

  - `resource: optional string or null`

    OAuth resource indicator.

  - `scope: optional string or null`

    OAuth scope for the refresh request.

### Beta Managed Agents MCP OAuth Refresh Update Params

- `BetaManagedAgentsMCPOAuthRefreshUpdateParams object`

  Parameters for updating OAuth refresh token configuration.

  - `refresh_token: optional string or null`

    The new OAuth refresh token to replace the stored one.

    minLength: 1, maxLength: 8192

  - `scope: optional string or null`

    The new OAuth scope for refresh requests. Send an empty string to clear the stored scope.

    maxLength: 8192

  - `token_endpoint_auth: optional BetaManagedAgentsTokenEndpointAuthBasicUpdateParam or BetaManagedAgentsTokenEndpointAuthPostUpdateParam`

    - `BetaManagedAgentsTokenEndpointAuthBasicUpdateParam object`

      Updated HTTP Basic authentication parameters for the token endpoint.

      - `type: "client_secret_basic"`

      - `client_secret: optional string or null`

        A new OAuth client secret to replace the stored one.

        The credential must already use `client_secret_basic` or `client_secret_post`. It keeps its current `token_endpoint_auth` type, even if the `type` sent with this secret is the other one.

        minLength: 1, maxLength: 512

    - `BetaManagedAgentsTokenEndpointAuthPostUpdateParam object`

      Updated POST body authentication parameters for the token endpoint.

      - `type: "client_secret_post"`

      - `client_secret: optional string or null`

        A new OAuth client secret to replace the stored one.

        The credential must already use `client_secret_basic` or `client_secret_post`. It keeps its current `token_endpoint_auth` type, even if the `type` sent with this secret is the other one.

        minLength: 1, maxLength: 512

### Beta Managed Agents MCP OAuth Update Params

- `BetaManagedAgentsMCPOAuthUpdateParams object`

  Parameters for updating an MCP OAuth credential. The `mcp_server_url` is immutable.

  - `type: "mcp_oauth"`

  - `access_token: optional string or null`

    The new OAuth access token to replace the stored one.

    minLength: 1, maxLength: 8192, pattern: ^[^\x00-\x1f\x7f]*$

  - `expires_at: optional string or null`

    When the credential's access token expires, in RFC 3339. Leave it out to keep the stored expiry.

    If you send a new `access_token`, send its `expires_at` too, or the new token keeps the old expiry.

    Must be in the future.

    format: date-time

  - `refresh: optional BetaManagedAgentsMCPOAuthRefreshUpdateParams or null`

    Updated refresh token configuration.

    - `refresh_token: optional string or null`

      The new OAuth refresh token to replace the stored one.

      minLength: 1, maxLength: 8192

    - `scope: optional string or null`

      The new OAuth scope for refresh requests. Send an empty string to clear the stored scope.

      maxLength: 8192

    - `token_endpoint_auth: optional BetaManagedAgentsTokenEndpointAuthBasicUpdateParam or BetaManagedAgentsTokenEndpointAuthPostUpdateParam`

      - `BetaManagedAgentsTokenEndpointAuthBasicUpdateParam object`

        Updated HTTP Basic authentication parameters for the token endpoint.

        - `type: "client_secret_basic"`

        - `client_secret: optional string or null`

          A new OAuth client secret to replace the stored one.

          The credential must already use `client_secret_basic` or `client_secret_post`. It keeps its current `token_endpoint_auth` type, even if the `type` sent with this secret is the other one.

          minLength: 1, maxLength: 512

      - `BetaManagedAgentsTokenEndpointAuthPostUpdateParam object`

        Updated POST body authentication parameters for the token endpoint.

        - `type: "client_secret_post"`

        - `client_secret: optional string or null`

          A new OAuth client secret to replace the stored one.

          The credential must already use `client_secret_basic` or `client_secret_post`. It keeps its current `token_endpoint_auth` type, even if the `type` sent with this secret is the other one.

          minLength: 1, maxLength: 512

### Beta Managed Agents MCP Probe

- `BetaManagedAgentsMCPProbe object`

  The failing step of an MCP validation probe.

  - `http_response: BetaManagedAgentsRefreshHTTPResponse or null`

    The HTTP error response from the MCP server, or `null` if the MCP server didn't return one for the failing step, for example after a timeout or a DNS or TLS failure.

    - `body: string`

      Response body. May be truncated and has sensitive values scrubbed.

    - `body_truncated: boolean`

      Whether `body` was truncated.

    - `content_type: string`

      Value of the `Content-Type` response header.

    - `status_code: number`

      HTTP status code.

      format: int32

  - `method: string`

    The MCP method that failed (for example `initialize` or `tools/list`).

### Beta Managed Agents Refresh HTTP Response

- `BetaManagedAgentsRefreshHTTPResponse object`

  An HTTP response captured during a credential validation probe.

  - `body: string`

    Response body. May be truncated and has sensitive values scrubbed.

  - `body_truncated: boolean`

    Whether `body` was truncated.

  - `content_type: string`

    Value of the `Content-Type` response header.

  - `status_code: number`

    HTTP status code.

    format: int32

### Beta Managed Agents Refresh Object

- `BetaManagedAgentsRefreshObject object`

  Outcome of a refresh-token exchange attempted during credential validation.

  - `http_response: BetaManagedAgentsRefreshHTTPResponse or null`

    The captured HTTP error response from the token endpoint. Populated only when `status` is `failed`.

    - `body: string`

      Response body. May be truncated and has sensitive values scrubbed.

    - `body_truncated: boolean`

      Whether `body` was truncated.

    - `content_type: string`

      Value of the `Content-Type` response header.

    - `status_code: number`

      HTTP status code.

      format: int32

  - `status: "succeeded" or "failed" or "connect_error" or "no_refresh_token"`

    Outcome of the refresh attempt.

    - `"succeeded"`

      The token endpoint returned a new access token.

    - `"failed"`

      The token endpoint returned an error response. See `http_response` for detail.

    - `"connect_error"`

      The token endpoint could not be reached (DNS, TLS, or connection error).

    - `"no_refresh_token"`

      No refresh token is stored for the credential, so no exchange was attempted.

### Beta Managed Agents Static Bearer Auth Response

- `BetaManagedAgentsStaticBearerAuthResponse object`

  Static bearer token credential details for an MCP server.

  - `type: "static_bearer"`

  - `mcp_server_url: string`

    URL of the MCP server this credential authenticates against.

### Beta Managed Agents Static Bearer Create Params

- `BetaManagedAgentsStaticBearerCreateParams object`

  Parameters for creating a static bearer token credential.

  - `type: "static_bearer"`

  - `token: string`

    The static bearer token to send to the MCP server, such as an API key or personal access token.

    minLength: 1, maxLength: 8192, pattern: ^[^\x00-\x1f\x7f]*$

  - `mcp_server_url: string`

    URL of the MCP server this credential authenticates against.

    minLength: 1, maxLength: 2047

### Beta Managed Agents Static Bearer Update Params

- `BetaManagedAgentsStaticBearerUpdateParams object`

  Parameters for updating a static bearer token credential. The `mcp_server_url` is immutable.

  - `type: "static_bearer"`

  - `token: optional string or null`

    The new static bearer token to replace the stored one.

    minLength: 1, maxLength: 8192, pattern: ^[^\x00-\x1f\x7f]*$

### Beta Managed Agents Token Endpoint Auth Basic Param

- `BetaManagedAgentsTokenEndpointAuthBasicParam object`

  Token endpoint uses HTTP Basic authentication with client credentials.

  - `type: "client_secret_basic"`

  - `client_secret: string`

    The OAuth client secret, sent to `token_endpoint` with HTTP Basic authentication.

    minLength: 1, maxLength: 512

### Beta Managed Agents Token Endpoint Auth Basic Response

- `BetaManagedAgentsTokenEndpointAuthBasicResponse object`

  Token endpoint uses HTTP Basic authentication with client credentials.

  - `type: "client_secret_basic"`

### Beta Managed Agents Token Endpoint Auth Basic Update Param

- `BetaManagedAgentsTokenEndpointAuthBasicUpdateParam object`

  Updated HTTP Basic authentication parameters for the token endpoint.

  - `type: "client_secret_basic"`

  - `client_secret: optional string or null`

    A new OAuth client secret to replace the stored one.

    The credential must already use `client_secret_basic` or `client_secret_post`. It keeps its current `token_endpoint_auth` type, even if the `type` sent with this secret is the other one.

    minLength: 1, maxLength: 512

### Beta Managed Agents Token Endpoint Auth None Param

- `BetaManagedAgentsTokenEndpointAuthNoneParam object`

  Token endpoint requires no client authentication.

  - `type: "none"`

### Beta Managed Agents Token Endpoint Auth None Response

- `BetaManagedAgentsTokenEndpointAuthNoneResponse object`

  Token endpoint requires no client authentication.

  - `type: "none"`

### Beta Managed Agents Token Endpoint Auth Post Param

- `BetaManagedAgentsTokenEndpointAuthPostParam object`

  Token endpoint uses POST body authentication with client credentials.

  - `type: "client_secret_post"`

  - `client_secret: string`

    The OAuth client secret, sent to `token_endpoint` in the POST body.

    minLength: 1, maxLength: 512

### Beta Managed Agents Token Endpoint Auth Post Response

- `BetaManagedAgentsTokenEndpointAuthPostResponse object`

  Token endpoint uses POST body authentication with client credentials.

  - `type: "client_secret_post"`

### Beta Managed Agents Token Endpoint Auth Post Update Param

- `BetaManagedAgentsTokenEndpointAuthPostUpdateParam object`

  Updated POST body authentication parameters for the token endpoint.

  - `type: "client_secret_post"`

  - `client_secret: optional string or null`

    A new OAuth client secret to replace the stored one.

    The credential must already use `client_secret_basic` or `client_secret_post`. It keeps its current `token_endpoint_auth` type, even if the `type` sent with this secret is the other one.

    minLength: 1, maxLength: 512

### Beta Managed Agents Unrestricted Credential Networking Params

- `BetaManagedAgentsUnrestrictedCredentialNetworkingParams object`

  Substitute the secret on any host the session's Environment network policy permits egress to. The Environment's network policy is the only boundary on where the secret can reach.

  - `type: "unrestricted"`

### Beta Managed Agents Unrestricted Credential Networking Response

- `BetaManagedAgentsUnrestrictedCredentialNetworkingResponse object`

  The secret is substituted on any host the session's Environment network policy permits egress to.

  - `type: "unrestricted"`