---
title: Credentials
url: https://platform.claude.com/docs/en/api/beta/organization/claude_tag/bundles/credentials
---

# Credentials

## List Bundle Credentials

**GET** `/v1/organizations/claude_tag/bundles/{bundle_id}/credentials`

List the credentials a Bundle holds, newest first by `created_at`. No secret is returned.

### Path parameters

- `bundle_id: string`

  The Bundle's identifier, starting with `capp_`.

### Query parameters

- `limit: optional number`

  Number of items to return per page, between 1 and 100. Defaults to 20.

  format: int32, maximum: 100

- `page: optional string`

  Opaque cursor from a previous response's `next_page`.

### Headers

- `"anthropic-version": optional string`

  The version of the Claude API you want to use.

  Read more about versioning and our version history [here](https://platform.claude.com/docs/en/api/versioning?sdk=http).

- `"anthropic-beta": optional array of AnthropicBeta`

  This endpoint is in beta: requests must send `experimental-claude-tag-2026-10-21` in this header.

  - `string`

  - `"computer-use-2024-10-22"`

  - `"computer-use-2025-01-24"`

  - `"output-128k-2025-02-19"`

  - `"mcp-client-2025-04-04"`

  - `"mcp-client-2025-11-20"`

  - `"dev-full-thinking-2025-05-14"`

  - `"interleaved-thinking-2025-05-14"`

  - `"code-execution-2025-05-22"`

  - `"context-1m-2025-08-07"`

  - `"context-management-2025-06-27"`

  - `"model-context-window-exceeded-2025-08-26"`

  - `"fast-mode-2026-02-01"`

  - `"output-300k-2026-03-24"`

  - `"user-profiles-2026-03-24"`

  - `"user-profiles-2026-08-18"`

  - `"user-profiles-2026-09-04"`

  - `"advisor-tool-2026-03-01"`

  - `"managed-agents-2026-04-01"`

  - `"dreaming-2026-04-21"`

  - `"thinking-token-count-2026-05-13"`

  - `"server-side-fallback-2026-06-01"`

  - `"server-side-fallback-2026-07-01"`

  - `"fallback-credit-2026-06-01"`

  - `"fallback-credit-2026-07-01"`

  - `"agent-memory-2026-07-22"`

  - `"mid-conversation-tool-changes-2026-07-01"`

  - `"compact-2026-01-12"`

  - `"computer-use-2025-11-24"`

  - `"mcp-tunnels-2026-06-22"`

  - `"structured-outputs-2025-11-13"`

  - `"task-budgets-2026-03-13"`

  - `"thinking-display-updates-2026-08-18"`

  - `"mid-conversation-output-config-2026-07-01"`

  - `"thinking-binding-controls-2026-08-01"`

  - `"mid-conversation-system-clear-at-2026-08-21"`

  - `"compact-2026-09-04"`

  - `"inline-tools-2026-09-15"`

  - `"mcp-client-2026-09-15"`

  - `"ce-plugins-2026-09-01"`

  - `"spend-limit-reads-2026-09-26"`

  - `"telemetry-destinations-2026-08-11"`

  - `"webhooks-2026-10-07"`

  - `"admin-user-sign-out-2026-10-08"`

  - `"message-threads-2026-08-12"`

  - `"analytics-usage-cost-2026-08-24"`

  - `"experimental-claude-tag-2026-10-21"`

  - `"admin-ip-allowlist-2026-10-22"`

  - `"ce-claude-code-managed-settings-2026-10-06"`

  - `"ce-connectors-2026-09-16"`

  - `"ce-project-tags-2026-10-09"`

  - `"efs-2026-10-01"`

  - `"google-managed-data-controls-2026-09-01"`

  - `"mcp-client-2026-11-21"`

  - `"platform-efs-attestation-2026-11-05"`

  - `"resumption-2026-10-08"`

  - `"thinking-display-titles-2026-12-01"`

  - `"user-profiles-billing-2026-10-01"`

### Returns

- `data: array of BetaClaudeTagBundleCredential`

  Credentials on this page, newest first.

  - `type: "bundle_credential"`

  - `id: string`

    The credential's identifier. Starts with `apc_`.

  - `allowed_hosts: array of string`

    The hosts the credential is sent to. An entry is a hostname, or `*.` followed by a domain, which covers the hosts under that domain and not the domain itself. Never empty.

  - `auth: BetaClaudeTagBundleCredentialAuth`

    How the credential authenticates.

    - `BetaClaudeTagBundleCredentialBearerAuth object`

      The credential sends fixed headers.

      - `type: "bearer"`

      - `headers: array of BetaClaudeTagBundleCredentialHeader`

        The headers it sends. Their values are never returned.

        - `name: string`

          The header's name.

    - `BetaClaudeTagBundleCredentialBasicAuth object`

      The credential sends a username and password by HTTP Basic authentication. Neither is returned.

      - `type: "basic"`

    - `BetaClaudeTagBundleCredentialAnthropicOIDCAuth object`

      A credential of the type `anthropic_oidc`, which is managed in claude.ai.

      - `type: "anthropic_oidc"`

    - `BetaClaudeTagBundleCredentialAWSSigV4Auth object`

      A credential of the type `aws_sigv4`, which is managed in claude.ai.

      - `type: "aws_sigv4"`

    - `BetaClaudeTagBundleCredentialBodyParamAuth object`

      A credential of the type `body_param`, which is managed in claude.ai.

      - `type: "body_param"`

    - `BetaClaudeTagBundleCredentialGCPServiceAccountKeyAuth object`

      An access token that Claude Tag gets with a Google Cloud service-account key.

      - `type: "gcp_service_account_key"`

      - `scope: string`

        The scope of its access tokens.

      - `subject: string or null`

        The email address of the Google Workspace user it acts as. Null when it acts as the service account.

    - `BetaClaudeTagBundleCredentialMCPOAuthAuth object`

      A credential of the type `mcp_oauth`, which is managed in claude.ai.

      - `type: "mcp_oauth"`

    - `BetaClaudeTagBundleCredentialOAuth2AuthorizationCodeAuth object`

      A credential of the type `oauth2_authorization_code`, which is managed in claude.ai.

      - `type: "oauth2_authorization_code"`

    - `BetaClaudeTagBundleCredentialOAuth2ClientCredentialsAuth object`

      A credential of the type `oauth2_client_credentials`, which is managed in claude.ai.

      - `type: "oauth2_client_credentials"`

    - `BetaClaudeTagBundleCredentialOAuth2JWTBearerAuth object`

      An access token that Claude Tag gets with a signed JWT (RFC 7523).

      - `type: "oauth2_jwt_bearer"`

      - `audience: string`

        The JWT's `aud` claim.

      - `issuer: string`

        The JWT's `iss` claim.

      - `jwt_lifetime_seconds: number`

        How many seconds each JWT is valid.

        format: int32

      - `scope: string or null`

        The JWT's `scope` claim. Null when it has none.

      - `subject: string or null`

        The JWT's `sub` claim. Null when it has none.

      - `token_endpoint: string`

        The URL that exchanges the JWT for an access token.

    - `BetaClaudeTagBundleCredentialGCPIAPAuth object`

      A credential of the type `gcp_iap`, which is managed in claude.ai.

      - `type: "gcp_iap"`

  - `bundle_id: string`

    The Bundle's identifier. Starts with `capp_`.

  - `created_at: string`

    Time the credential was created.

    format: date-time

  - `display_name: string`

    The credential's name. Always set.

  - `last_used_at: string or null`

    Time the credential was last sent. Null when it never was. It can trail the last use.

    format: date-time

  - `path_prefixes: array of string or null`

    The starts of the paths the credential is sent to. Empty when every path is allowed. Null when `read_only` is true.

  - `read_only: boolean`

    True when this API cannot update or delete the credential. A person changes it in claude.ai.

  - `updated_at: string`

    Time of the last change to the credential.

    format: date-time

- `next_page: string or null`

  Cursor for the next page. Null on the last page.

### Errors

Any method can also return the general [HTTP errors](https://platform.claude.com/docs/en/api/errors?sdk=http).

Each code below is the value of `error.details.error_code` in the response body.

- `api_key_scope_missing` (HTTP status 403)

  The API key lacks the scope the request needs: `read:claude_tag` for a read, `write:claude_tag` for a change.

- `claude_tag_writes_not_enabled` (HTTP status 403)

  Changes through the Claude Tag API are not enabled for the organization.

- `compliance_configuration_restricted` (HTTP status 403)

  The organization's compliance configuration does not let Claude Tag store anything new.

- `organization_level_scoped_api_key_required` (HTTP status 403)

  The credential is not a scoped API key that is bound at the organization level.

### Example

```bash
curl https://api.anthropic.com/v1/organizations/claude_tag/bundles/$BUNDLE_ID/credentials \
    -H 'anthropic-version: 2026-10-21' \
    -H 'anthropic-beta: experimental-claude-tag-2026-10-21' \
    -H "Authorization: Bearer $ANTHROPIC_API_KEY"
```

#### Response (200)

```json
{
  "data": [
    {
      "id": "apc_01SvpyRQK3nN6eH9uhRA7n1q",
      "allowed_hosts": [
        "api.example.com"
      ],
      "auth": {
        "headers": [
          {
            "name": "Authorization"
          }
        ],
        "type": "bearer"
      },
      "bundle_id": "capp_011CZkZjLP1cWxj5EtMmdgbq",
      "created_at": "2026-12-09T18:00:00Z",
      "display_name": "Internal billing API",
      "last_used_at": null,
      "path_prefixes": [
        "/api/v1/"
      ],
      "read_only": false,
      "type": "bundle_credential",
      "updated_at": "2026-12-09T18:00:00Z"
    }
  ],
  "next_page": "next_page"
}
```

## Create Bundle Credential

**POST** `/v1/organizations/claude_tag/bundles/{bundle_id}/credentials`

Add a credential to a Bundle. Sessions that use the Bundle can then reach the credential's hosts and paths with any HTTP method. Claude Tag adds the credential to those requests. In an Anthropic-hosted environment, this does not apply to Claude's fetch tool or to API requests and Git operations on GitHub. The secret is not tried against the service, and no response returns it. The request can be sent again after a timeout or a 5xx: it returns 409 if the credential was stored.

### Path parameters

- `bundle_id: string`

  The Bundle's identifier, starting with `capp_`.

### Headers

- `"anthropic-version": optional string`

  The version of the Claude API you want to use.

  Read more about versioning and our version history [here](https://platform.claude.com/docs/en/api/versioning?sdk=http).

- `"anthropic-beta": optional array of AnthropicBeta`

  This endpoint is in beta: requests must send `experimental-claude-tag-2026-10-21` in this header.

  - `string`

  - `"computer-use-2024-10-22"`

  - `"computer-use-2025-01-24"`

  - `"output-128k-2025-02-19"`

  - `"mcp-client-2025-04-04"`

  - `"mcp-client-2025-11-20"`

  - `"dev-full-thinking-2025-05-14"`

  - `"interleaved-thinking-2025-05-14"`

  - `"code-execution-2025-05-22"`

  - `"context-1m-2025-08-07"`

  - `"context-management-2025-06-27"`

  - `"model-context-window-exceeded-2025-08-26"`

  - `"fast-mode-2026-02-01"`

  - `"output-300k-2026-03-24"`

  - `"user-profiles-2026-03-24"`

  - `"user-profiles-2026-08-18"`

  - `"user-profiles-2026-09-04"`

  - `"advisor-tool-2026-03-01"`

  - `"managed-agents-2026-04-01"`

  - `"dreaming-2026-04-21"`

  - `"thinking-token-count-2026-05-13"`

  - `"server-side-fallback-2026-06-01"`

  - `"server-side-fallback-2026-07-01"`

  - `"fallback-credit-2026-06-01"`

  - `"fallback-credit-2026-07-01"`

  - `"agent-memory-2026-07-22"`

  - `"mid-conversation-tool-changes-2026-07-01"`

  - `"compact-2026-01-12"`

  - `"computer-use-2025-11-24"`

  - `"mcp-tunnels-2026-06-22"`

  - `"structured-outputs-2025-11-13"`

  - `"task-budgets-2026-03-13"`

  - `"thinking-display-updates-2026-08-18"`

  - `"mid-conversation-output-config-2026-07-01"`

  - `"thinking-binding-controls-2026-08-01"`

  - `"mid-conversation-system-clear-at-2026-08-21"`

  - `"compact-2026-09-04"`

  - `"inline-tools-2026-09-15"`

  - `"mcp-client-2026-09-15"`

  - `"ce-plugins-2026-09-01"`

  - `"spend-limit-reads-2026-09-26"`

  - `"telemetry-destinations-2026-08-11"`

  - `"webhooks-2026-10-07"`

  - `"admin-user-sign-out-2026-10-08"`

  - `"message-threads-2026-08-12"`

  - `"analytics-usage-cost-2026-08-24"`

  - `"experimental-claude-tag-2026-10-21"`

  - `"admin-ip-allowlist-2026-10-22"`

  - `"ce-claude-code-managed-settings-2026-10-06"`

  - `"ce-connectors-2026-09-16"`

  - `"ce-project-tags-2026-10-09"`

  - `"efs-2026-10-01"`

  - `"google-managed-data-controls-2026-09-01"`

  - `"mcp-client-2026-11-21"`

  - `"platform-efs-attestation-2026-11-05"`

  - `"resumption-2026-10-08"`

  - `"thinking-display-titles-2026-12-01"`

  - `"user-profiles-billing-2026-10-01"`

### Body parameters

- `allowed_hosts: array of string`

  The hosts to send the credential to. 1 to 100 entries. An entry is a hostname, or `*.` followed by a domain.

- `auth: BetaClaudeTagBundleCredentialAuthParam`

  How the credential authenticates.

  - `BetaClaudeTagBundleCredentialBearerAuthParam object`

    Send fixed headers. Each replaces a header of the same name that the session sent.

    - `type: "bearer"`

    - `headers: array of BetaClaudeTagBundleCredentialHeaderParam`

      The headers to send, 1 to 16.

      - `name: string`

        An HTTP header name, up to 128 bytes.

      - `value: string`

        The header's whole value, with any scheme, as in `Bearer sk_...`. Up to 8,192 bytes. Never returned.

  - `BetaClaudeTagBundleCredentialBasicAuthParam object`

    Send a username and password by HTTP Basic authentication.

    - `type: "basic"`

    - `password: string`

      The password, up to 8,192 bytes. It can be empty. Never returned.

    - `username: string`

      The username, 1 to 512 bytes. Never returned.

  - `BetaClaudeTagBundleCredentialGCPServiceAccountKeyAuthParam object`

    Send an access token that Claude Tag gets with a Google Cloud service-account key.

    - `type: "gcp_service_account_key"`

    - `key: string`

      The JSON key file of a Google Cloud service account. Never returned.

    - `scope: string`

      One or more OAuth scopes, separated by spaces.

    - `subject: optional string or null`

      The email address of the Google Workspace user to act as. Null acts as the service account.

  - `BetaClaudeTagBundleCredentialOAuth2JWTBearerAuthParam object`

    Send an access token that Claude Tag gets with a signed JWT (RFC 7523).

    - `type: "oauth2_jwt_bearer"`

    - `audience: string`

      The JWT's `aud` claim.

    - `issuer: string`

      The JWT's `iss` claim.

    - `private_key: string`

      An unencrypted RSA private key in PEM format. Never returned.

    - `token_endpoint: string`

      The HTTPS URL that exchanges the JWT for an access token.

    - `jwt_lifetime_seconds: optional number or null`

      How many seconds each JWT is valid, 1 to 3,600. Defaults to 300.

      format: int32

    - `scope: optional string or null`

      The JWT's `scope` claim. Null sends none.

    - `subject: optional string or null`

      The JWT's `sub` claim. Null sends none.

- `display_name: string`

  A single-line name, up to 255 characters.

- `path_prefixes: optional array of string or null`

  The starts of the paths to send the credential to. Up to 8 entries of up to 128 bytes, each starting with `/`. Null or an empty list allows every path.

### Returns

- `BetaClaudeTagBundleCredential object`

  A secret a Bundle holds for an outside service. Claude Tag adds it to the requests that a session sends to that service, and does not give it to the session.

  - `type: "bundle_credential"`

  - `id: string`

    The credential's identifier. Starts with `apc_`.

  - `allowed_hosts: array of string`

    The hosts the credential is sent to. An entry is a hostname, or `*.` followed by a domain, which covers the hosts under that domain and not the domain itself. Never empty.

  - `auth: BetaClaudeTagBundleCredentialAuth`

    How the credential authenticates.

    - `BetaClaudeTagBundleCredentialBearerAuth object`

      The credential sends fixed headers.

      - `type: "bearer"`

      - `headers: array of BetaClaudeTagBundleCredentialHeader`

        The headers it sends. Their values are never returned.

        - `name: string`

          The header's name.

    - `BetaClaudeTagBundleCredentialBasicAuth object`

      The credential sends a username and password by HTTP Basic authentication. Neither is returned.

      - `type: "basic"`

    - `BetaClaudeTagBundleCredentialAnthropicOIDCAuth object`

      A credential of the type `anthropic_oidc`, which is managed in claude.ai.

      - `type: "anthropic_oidc"`

    - `BetaClaudeTagBundleCredentialAWSSigV4Auth object`

      A credential of the type `aws_sigv4`, which is managed in claude.ai.

      - `type: "aws_sigv4"`

    - `BetaClaudeTagBundleCredentialBodyParamAuth object`

      A credential of the type `body_param`, which is managed in claude.ai.

      - `type: "body_param"`

    - `BetaClaudeTagBundleCredentialGCPServiceAccountKeyAuth object`

      An access token that Claude Tag gets with a Google Cloud service-account key.

      - `type: "gcp_service_account_key"`

      - `scope: string`

        The scope of its access tokens.

      - `subject: string or null`

        The email address of the Google Workspace user it acts as. Null when it acts as the service account.

    - `BetaClaudeTagBundleCredentialMCPOAuthAuth object`

      A credential of the type `mcp_oauth`, which is managed in claude.ai.

      - `type: "mcp_oauth"`

    - `BetaClaudeTagBundleCredentialOAuth2AuthorizationCodeAuth object`

      A credential of the type `oauth2_authorization_code`, which is managed in claude.ai.

      - `type: "oauth2_authorization_code"`

    - `BetaClaudeTagBundleCredentialOAuth2ClientCredentialsAuth object`

      A credential of the type `oauth2_client_credentials`, which is managed in claude.ai.

      - `type: "oauth2_client_credentials"`

    - `BetaClaudeTagBundleCredentialOAuth2JWTBearerAuth object`

      An access token that Claude Tag gets with a signed JWT (RFC 7523).

      - `type: "oauth2_jwt_bearer"`

      - `audience: string`

        The JWT's `aud` claim.

      - `issuer: string`

        The JWT's `iss` claim.

      - `jwt_lifetime_seconds: number`

        How many seconds each JWT is valid.

        format: int32

      - `scope: string or null`

        The JWT's `scope` claim. Null when it has none.

      - `subject: string or null`

        The JWT's `sub` claim. Null when it has none.

      - `token_endpoint: string`

        The URL that exchanges the JWT for an access token.

    - `BetaClaudeTagBundleCredentialGCPIAPAuth object`

      A credential of the type `gcp_iap`, which is managed in claude.ai.

      - `type: "gcp_iap"`

  - `bundle_id: string`

    The Bundle's identifier. Starts with `capp_`.

  - `created_at: string`

    Time the credential was created.

    format: date-time

  - `display_name: string`

    The credential's name. Always set.

  - `last_used_at: string or null`

    Time the credential was last sent. Null when it never was. It can trail the last use.

    format: date-time

  - `path_prefixes: array of string or null`

    The starts of the paths the credential is sent to. Empty when every path is allowed. Null when `read_only` is true.

  - `read_only: boolean`

    True when this API cannot update or delete the credential. A person changes it in claude.ai.

  - `updated_at: string`

    Time of the last change to the credential.

    format: date-time

### Errors

Any method can also return the general [HTTP errors](https://platform.claude.com/docs/en/api/errors?sdk=http).

Each code below is the value of `error.details.error_code` in the response body.

- `bundle_attachment_not_supported` (HTTP status 400)

  The Bundle has an attachment this API does not support editing, so the Bundle can be changed only in claude.ai.

- `bundle_on_call` (HTTP status 400)

  This Bundle is managed in claude.ai and can't be changed through the API.

- `cmek_not_ruled_out` (HTTP status 400)

  The request is not supported for an organization that may use customer-managed encryption keys.

- `cmek_operation_unsupported` (HTTP status 400)

  The request is not supported for an organization that uses customer-managed encryption keys.

- `credential_auth_required` (HTTP status 400)

  The update lets the credential match a request that it did not match before, or changes a setting in `auth`, and leaves the secret out.

- `credential_host_not_allowed` (HTTP status 400)

  The request includes a host that no credential may reach.

- `credential_host_restricted` (HTTP status 400)

  The organization has a network rule that blocks requests to a host in the request or requires approval for them.

- `credential_limit_exceeded` (HTTP status 400)

  The Bundle holds as many credentials as it can. Only a create returns this.

- `api_key_scope_missing` (HTTP status 403)

  The API key lacks the scope the request needs: `read:claude_tag` for a read, `write:claude_tag` for a change.

- `claude_tag_writes_not_enabled` (HTTP status 403)

  Changes through the Claude Tag API are not enabled for the organization.

- `compliance_configuration_restricted` (HTTP status 403)

  The organization's compliance configuration does not let Claude Tag store anything new.

- `organization_level_scoped_api_key_required` (HTTP status 403)

  The credential is not a scoped API key that is bound at the organization level.

- `remote_sessions_not_enabled` (HTTP status 403)

  Remote sessions are not enabled for the organization.

- `credential_already_exists` (HTTP status 409)

  Another credential of the Bundle has the same `allowed_hosts` and `path_prefixes`.

- `credential_host_in_use` (HTTP status 409)

  `allowed_hosts` covers a host that a read-only credential of the Bundle also covers.

### Example

```bash
curl https://api.anthropic.com/v1/organizations/claude_tag/bundles/$BUNDLE_ID/credentials \
    -H 'Content-Type: application/json' \
    -H 'anthropic-version: 2026-10-21' \
    -H 'anthropic-beta: experimental-claude-tag-2026-10-21' \
    -H "Authorization: Bearer $ANTHROPIC_API_KEY" \
    -d '{
          "allowed_hosts": [
            "api.example.com"
          ],
          "auth": {
            "headers": [
              {
                "name": "Authorization",
                "value": "Bearer YOUR_TOKEN"
              }
            ],
            "type": "bearer"
          },
          "display_name": "Internal billing API"
        }'
```

#### Response (200)

```json
{
  "id": "apc_01SvpyRQK3nN6eH9uhRA7n1q",
  "allowed_hosts": [
    "api.example.com"
  ],
  "auth": {
    "headers": [
      {
        "name": "Authorization"
      }
    ],
    "type": "bearer"
  },
  "bundle_id": "capp_011CZkZjLP1cWxj5EtMmdgbq",
  "created_at": "2026-12-09T18:00:00Z",
  "display_name": "Internal billing API",
  "last_used_at": null,
  "path_prefixes": [
    "/api/v1/"
  ],
  "read_only": false,
  "type": "bundle_credential",
  "updated_at": "2026-12-09T18:00:00Z"
}
```

## Get Bundle Credential

**GET** `/v1/organizations/claude_tag/bundles/{bundle_id}/credentials/{credential_id}`

Get one credential of a Bundle. No secret is returned.

### Path parameters

- `bundle_id: string`

  The Bundle's identifier, starting with `capp_`.

- `credential_id: string`

  The credential's identifier, starting with `apc_`.

### Headers

- `"anthropic-version": optional string`

  The version of the Claude API you want to use.

  Read more about versioning and our version history [here](https://platform.claude.com/docs/en/api/versioning?sdk=http).

- `"anthropic-beta": optional array of AnthropicBeta`

  This endpoint is in beta: requests must send `experimental-claude-tag-2026-10-21` in this header.

  - `string`

  - `"computer-use-2024-10-22"`

  - `"computer-use-2025-01-24"`

  - `"output-128k-2025-02-19"`

  - `"mcp-client-2025-04-04"`

  - `"mcp-client-2025-11-20"`

  - `"dev-full-thinking-2025-05-14"`

  - `"interleaved-thinking-2025-05-14"`

  - `"code-execution-2025-05-22"`

  - `"context-1m-2025-08-07"`

  - `"context-management-2025-06-27"`

  - `"model-context-window-exceeded-2025-08-26"`

  - `"fast-mode-2026-02-01"`

  - `"output-300k-2026-03-24"`

  - `"user-profiles-2026-03-24"`

  - `"user-profiles-2026-08-18"`

  - `"user-profiles-2026-09-04"`

  - `"advisor-tool-2026-03-01"`

  - `"managed-agents-2026-04-01"`

  - `"dreaming-2026-04-21"`

  - `"thinking-token-count-2026-05-13"`

  - `"server-side-fallback-2026-06-01"`

  - `"server-side-fallback-2026-07-01"`

  - `"fallback-credit-2026-06-01"`

  - `"fallback-credit-2026-07-01"`

  - `"agent-memory-2026-07-22"`

  - `"mid-conversation-tool-changes-2026-07-01"`

  - `"compact-2026-01-12"`

  - `"computer-use-2025-11-24"`

  - `"mcp-tunnels-2026-06-22"`

  - `"structured-outputs-2025-11-13"`

  - `"task-budgets-2026-03-13"`

  - `"thinking-display-updates-2026-08-18"`

  - `"mid-conversation-output-config-2026-07-01"`

  - `"thinking-binding-controls-2026-08-01"`

  - `"mid-conversation-system-clear-at-2026-08-21"`

  - `"compact-2026-09-04"`

  - `"inline-tools-2026-09-15"`

  - `"mcp-client-2026-09-15"`

  - `"ce-plugins-2026-09-01"`

  - `"spend-limit-reads-2026-09-26"`

  - `"telemetry-destinations-2026-08-11"`

  - `"webhooks-2026-10-07"`

  - `"admin-user-sign-out-2026-10-08"`

  - `"message-threads-2026-08-12"`

  - `"analytics-usage-cost-2026-08-24"`

  - `"experimental-claude-tag-2026-10-21"`

  - `"admin-ip-allowlist-2026-10-22"`

  - `"ce-claude-code-managed-settings-2026-10-06"`

  - `"ce-connectors-2026-09-16"`

  - `"ce-project-tags-2026-10-09"`

  - `"efs-2026-10-01"`

  - `"google-managed-data-controls-2026-09-01"`

  - `"mcp-client-2026-11-21"`

  - `"platform-efs-attestation-2026-11-05"`

  - `"resumption-2026-10-08"`

  - `"thinking-display-titles-2026-12-01"`

  - `"user-profiles-billing-2026-10-01"`

### Returns

- `BetaClaudeTagBundleCredential object`

  A secret a Bundle holds for an outside service. Claude Tag adds it to the requests that a session sends to that service, and does not give it to the session.

  - `type: "bundle_credential"`

  - `id: string`

    The credential's identifier. Starts with `apc_`.

  - `allowed_hosts: array of string`

    The hosts the credential is sent to. An entry is a hostname, or `*.` followed by a domain, which covers the hosts under that domain and not the domain itself. Never empty.

  - `auth: BetaClaudeTagBundleCredentialAuth`

    How the credential authenticates.

    - `BetaClaudeTagBundleCredentialBearerAuth object`

      The credential sends fixed headers.

      - `type: "bearer"`

      - `headers: array of BetaClaudeTagBundleCredentialHeader`

        The headers it sends. Their values are never returned.

        - `name: string`

          The header's name.

    - `BetaClaudeTagBundleCredentialBasicAuth object`

      The credential sends a username and password by HTTP Basic authentication. Neither is returned.

      - `type: "basic"`

    - `BetaClaudeTagBundleCredentialAnthropicOIDCAuth object`

      A credential of the type `anthropic_oidc`, which is managed in claude.ai.

      - `type: "anthropic_oidc"`

    - `BetaClaudeTagBundleCredentialAWSSigV4Auth object`

      A credential of the type `aws_sigv4`, which is managed in claude.ai.

      - `type: "aws_sigv4"`

    - `BetaClaudeTagBundleCredentialBodyParamAuth object`

      A credential of the type `body_param`, which is managed in claude.ai.

      - `type: "body_param"`

    - `BetaClaudeTagBundleCredentialGCPServiceAccountKeyAuth object`

      An access token that Claude Tag gets with a Google Cloud service-account key.

      - `type: "gcp_service_account_key"`

      - `scope: string`

        The scope of its access tokens.

      - `subject: string or null`

        The email address of the Google Workspace user it acts as. Null when it acts as the service account.

    - `BetaClaudeTagBundleCredentialMCPOAuthAuth object`

      A credential of the type `mcp_oauth`, which is managed in claude.ai.

      - `type: "mcp_oauth"`

    - `BetaClaudeTagBundleCredentialOAuth2AuthorizationCodeAuth object`

      A credential of the type `oauth2_authorization_code`, which is managed in claude.ai.

      - `type: "oauth2_authorization_code"`

    - `BetaClaudeTagBundleCredentialOAuth2ClientCredentialsAuth object`

      A credential of the type `oauth2_client_credentials`, which is managed in claude.ai.

      - `type: "oauth2_client_credentials"`

    - `BetaClaudeTagBundleCredentialOAuth2JWTBearerAuth object`

      An access token that Claude Tag gets with a signed JWT (RFC 7523).

      - `type: "oauth2_jwt_bearer"`

      - `audience: string`

        The JWT's `aud` claim.

      - `issuer: string`

        The JWT's `iss` claim.

      - `jwt_lifetime_seconds: number`

        How many seconds each JWT is valid.

        format: int32

      - `scope: string or null`

        The JWT's `scope` claim. Null when it has none.

      - `subject: string or null`

        The JWT's `sub` claim. Null when it has none.

      - `token_endpoint: string`

        The URL that exchanges the JWT for an access token.

    - `BetaClaudeTagBundleCredentialGCPIAPAuth object`

      A credential of the type `gcp_iap`, which is managed in claude.ai.

      - `type: "gcp_iap"`

  - `bundle_id: string`

    The Bundle's identifier. Starts with `capp_`.

  - `created_at: string`

    Time the credential was created.

    format: date-time

  - `display_name: string`

    The credential's name. Always set.

  - `last_used_at: string or null`

    Time the credential was last sent. Null when it never was. It can trail the last use.

    format: date-time

  - `path_prefixes: array of string or null`

    The starts of the paths the credential is sent to. Empty when every path is allowed. Null when `read_only` is true.

  - `read_only: boolean`

    True when this API cannot update or delete the credential. A person changes it in claude.ai.

  - `updated_at: string`

    Time of the last change to the credential.

    format: date-time

### Errors

Any method can also return the general [HTTP errors](https://platform.claude.com/docs/en/api/errors?sdk=http).

Each code below is the value of `error.details.error_code` in the response body.

- `api_key_scope_missing` (HTTP status 403)

  The API key lacks the scope the request needs: `read:claude_tag` for a read, `write:claude_tag` for a change.

- `claude_tag_writes_not_enabled` (HTTP status 403)

  Changes through the Claude Tag API are not enabled for the organization.

- `compliance_configuration_restricted` (HTTP status 403)

  The organization's compliance configuration does not let Claude Tag store anything new.

- `organization_level_scoped_api_key_required` (HTTP status 403)

  The credential is not a scoped API key that is bound at the organization level.

### Example

```bash
curl https://api.anthropic.com/v1/organizations/claude_tag/bundles/$BUNDLE_ID/credentials/$CREDENTIAL_ID \
    -H 'anthropic-version: 2026-10-21' \
    -H 'anthropic-beta: experimental-claude-tag-2026-10-21' \
    -H "Authorization: Bearer $ANTHROPIC_API_KEY"
```

#### Response (200)

```json
{
  "id": "apc_01SvpyRQK3nN6eH9uhRA7n1q",
  "allowed_hosts": [
    "api.example.com"
  ],
  "auth": {
    "headers": [
      {
        "name": "Authorization"
      }
    ],
    "type": "bearer"
  },
  "bundle_id": "capp_011CZkZjLP1cWxj5EtMmdgbq",
  "created_at": "2026-12-09T18:00:00Z",
  "display_name": "Internal billing API",
  "last_used_at": null,
  "path_prefixes": [
    "/api/v1/"
  ],
  "read_only": false,
  "type": "bundle_credential",
  "updated_at": "2026-12-09T18:00:00Z"
}
```

## Update Bundle Credential

**POST** `/v1/organizations/claude_tag/bundles/{bundle_id}/credentials/{credential_id}`

Change a credential of a Bundle. It keeps its identifier. If any field is refused, no field is stored. A field left out is unchanged. You must include the secret if the update lets the credential match requests that it did not match before or changes a setting in `auth`. A credential whose `read_only` is true is changed in claude.ai.

### Path parameters

- `bundle_id: string`

  The Bundle's identifier, starting with `capp_`.

- `credential_id: string`

  The credential's identifier, starting with `apc_`.

### Headers

- `"anthropic-version": optional string`

  The version of the Claude API you want to use.

  Read more about versioning and our version history [here](https://platform.claude.com/docs/en/api/versioning?sdk=http).

- `"anthropic-beta": optional array of AnthropicBeta`

  This endpoint is in beta: requests must send `experimental-claude-tag-2026-10-21` in this header.

  - `string`

  - `"computer-use-2024-10-22"`

  - `"computer-use-2025-01-24"`

  - `"output-128k-2025-02-19"`

  - `"mcp-client-2025-04-04"`

  - `"mcp-client-2025-11-20"`

  - `"dev-full-thinking-2025-05-14"`

  - `"interleaved-thinking-2025-05-14"`

  - `"code-execution-2025-05-22"`

  - `"context-1m-2025-08-07"`

  - `"context-management-2025-06-27"`

  - `"model-context-window-exceeded-2025-08-26"`

  - `"fast-mode-2026-02-01"`

  - `"output-300k-2026-03-24"`

  - `"user-profiles-2026-03-24"`

  - `"user-profiles-2026-08-18"`

  - `"user-profiles-2026-09-04"`

  - `"advisor-tool-2026-03-01"`

  - `"managed-agents-2026-04-01"`

  - `"dreaming-2026-04-21"`

  - `"thinking-token-count-2026-05-13"`

  - `"server-side-fallback-2026-06-01"`

  - `"server-side-fallback-2026-07-01"`

  - `"fallback-credit-2026-06-01"`

  - `"fallback-credit-2026-07-01"`

  - `"agent-memory-2026-07-22"`

  - `"mid-conversation-tool-changes-2026-07-01"`

  - `"compact-2026-01-12"`

  - `"computer-use-2025-11-24"`

  - `"mcp-tunnels-2026-06-22"`

  - `"structured-outputs-2025-11-13"`

  - `"task-budgets-2026-03-13"`

  - `"thinking-display-updates-2026-08-18"`

  - `"mid-conversation-output-config-2026-07-01"`

  - `"thinking-binding-controls-2026-08-01"`

  - `"mid-conversation-system-clear-at-2026-08-21"`

  - `"compact-2026-09-04"`

  - `"inline-tools-2026-09-15"`

  - `"mcp-client-2026-09-15"`

  - `"ce-plugins-2026-09-01"`

  - `"spend-limit-reads-2026-09-26"`

  - `"telemetry-destinations-2026-08-11"`

  - `"webhooks-2026-10-07"`

  - `"admin-user-sign-out-2026-10-08"`

  - `"message-threads-2026-08-12"`

  - `"analytics-usage-cost-2026-08-24"`

  - `"experimental-claude-tag-2026-10-21"`

  - `"admin-ip-allowlist-2026-10-22"`

  - `"ce-claude-code-managed-settings-2026-10-06"`

  - `"ce-connectors-2026-09-16"`

  - `"ce-project-tags-2026-10-09"`

  - `"efs-2026-10-01"`

  - `"google-managed-data-controls-2026-09-01"`

  - `"mcp-client-2026-11-21"`

  - `"platform-efs-attestation-2026-11-05"`

  - `"resumption-2026-10-08"`

  - `"thinking-display-titles-2026-12-01"`

  - `"user-profiles-billing-2026-10-01"`

### Body parameters

- `allowed_hosts: optional array of string`

  The hosts to send the credential to, as the whole list. 1 to 100 entries. An entry is a hostname, or `*.` followed by a domain.

- `auth: optional BetaClaudeTagBundleCredentialAuthUpdate`

  How the credential authenticates. Its `type` must match the credential's. For `bearer` and `basic`, it replaces the whole object. For `gcp_service_account_key` and `oauth2_jwt_bearer`, a field left out is unchanged.

  - `BetaClaudeTagBundleCredentialBearerAuthParam object`

    Send fixed headers. Each replaces a header of the same name that the session sent.

    - `type: "bearer"`

    - `headers: array of BetaClaudeTagBundleCredentialHeaderParam`

      The headers to send, 1 to 16.

      - `name: string`

        An HTTP header name, up to 128 bytes.

      - `value: string`

        The header's whole value, with any scheme, as in `Bearer sk_...`. Up to 8,192 bytes. Never returned.

  - `BetaClaudeTagBundleCredentialBasicAuthParam object`

    Send a username and password by HTTP Basic authentication.

    - `type: "basic"`

    - `password: string`

      The password, up to 8,192 bytes. It can be empty. Never returned.

    - `username: string`

      The username, 1 to 512 bytes. Never returned.

  - `BetaClaudeTagBundleCredentialGCPServiceAccountKeyAuthUpdate object`

    Send an access token that Claude Tag gets with a Google Cloud service-account key. A field left out is unchanged.

    - `type: "gcp_service_account_key"`

    - `key: optional string`

      The JSON key file of a Google Cloud service account. Required when the update changes another field of `auth` or lets the credential match requests that it did not match before. Never returned.

    - `scope: optional string`

      One or more OAuth scopes, separated by spaces.

    - `subject: optional string or null`

      The email address of the Google Workspace user to act as. Null acts as the service account.

  - `BetaClaudeTagBundleCredentialOAuth2JWTBearerAuthUpdate object`

    Send an access token that Claude Tag gets with a signed JWT (RFC 7523). A field left out is unchanged.

    - `type: "oauth2_jwt_bearer"`

    - `audience: optional string`

      The JWT's `aud` claim.

    - `issuer: optional string`

      The JWT's `iss` claim.

    - `jwt_lifetime_seconds: optional number or null`

      How many seconds each JWT is valid, 1 to 3,600. Null resets it to 300.

      format: int32

    - `private_key: optional string`

      An unencrypted RSA private key in PEM format. Required when the update changes another field of `auth` or lets the credential match requests that it did not match before. A new key sent alone keeps the current `token_endpoint`, so check that URL first. Never returned.

    - `scope: optional string or null`

      The JWT's `scope` claim. Null sends none.

    - `subject: optional string or null`

      The JWT's `sub` claim. Null sends none.

    - `token_endpoint: optional string`

      The HTTPS URL that exchanges the JWT for an access token.

- `display_name: optional string`

  A single-line name, up to 255 characters.

- `path_prefixes: optional array of string or null`

  The starts of the paths to send the credential to, as the whole list. Up to 8 entries of up to 128 bytes, each starting with `/`. Null or an empty list allows every path.

### Returns

- `BetaClaudeTagBundleCredential object`

  A secret a Bundle holds for an outside service. Claude Tag adds it to the requests that a session sends to that service, and does not give it to the session.

  - `type: "bundle_credential"`

  - `id: string`

    The credential's identifier. Starts with `apc_`.

  - `allowed_hosts: array of string`

    The hosts the credential is sent to. An entry is a hostname, or `*.` followed by a domain, which covers the hosts under that domain and not the domain itself. Never empty.

  - `auth: BetaClaudeTagBundleCredentialAuth`

    How the credential authenticates.

    - `BetaClaudeTagBundleCredentialBearerAuth object`

      The credential sends fixed headers.

      - `type: "bearer"`

      - `headers: array of BetaClaudeTagBundleCredentialHeader`

        The headers it sends. Their values are never returned.

        - `name: string`

          The header's name.

    - `BetaClaudeTagBundleCredentialBasicAuth object`

      The credential sends a username and password by HTTP Basic authentication. Neither is returned.

      - `type: "basic"`

    - `BetaClaudeTagBundleCredentialAnthropicOIDCAuth object`

      A credential of the type `anthropic_oidc`, which is managed in claude.ai.

      - `type: "anthropic_oidc"`

    - `BetaClaudeTagBundleCredentialAWSSigV4Auth object`

      A credential of the type `aws_sigv4`, which is managed in claude.ai.

      - `type: "aws_sigv4"`

    - `BetaClaudeTagBundleCredentialBodyParamAuth object`

      A credential of the type `body_param`, which is managed in claude.ai.

      - `type: "body_param"`

    - `BetaClaudeTagBundleCredentialGCPServiceAccountKeyAuth object`

      An access token that Claude Tag gets with a Google Cloud service-account key.

      - `type: "gcp_service_account_key"`

      - `scope: string`

        The scope of its access tokens.

      - `subject: string or null`

        The email address of the Google Workspace user it acts as. Null when it acts as the service account.

    - `BetaClaudeTagBundleCredentialMCPOAuthAuth object`

      A credential of the type `mcp_oauth`, which is managed in claude.ai.

      - `type: "mcp_oauth"`

    - `BetaClaudeTagBundleCredentialOAuth2AuthorizationCodeAuth object`

      A credential of the type `oauth2_authorization_code`, which is managed in claude.ai.

      - `type: "oauth2_authorization_code"`

    - `BetaClaudeTagBundleCredentialOAuth2ClientCredentialsAuth object`

      A credential of the type `oauth2_client_credentials`, which is managed in claude.ai.

      - `type: "oauth2_client_credentials"`

    - `BetaClaudeTagBundleCredentialOAuth2JWTBearerAuth object`

      An access token that Claude Tag gets with a signed JWT (RFC 7523).

      - `type: "oauth2_jwt_bearer"`

      - `audience: string`

        The JWT's `aud` claim.

      - `issuer: string`

        The JWT's `iss` claim.

      - `jwt_lifetime_seconds: number`

        How many seconds each JWT is valid.

        format: int32

      - `scope: string or null`

        The JWT's `scope` claim. Null when it has none.

      - `subject: string or null`

        The JWT's `sub` claim. Null when it has none.

      - `token_endpoint: string`

        The URL that exchanges the JWT for an access token.

    - `BetaClaudeTagBundleCredentialGCPIAPAuth object`

      A credential of the type `gcp_iap`, which is managed in claude.ai.

      - `type: "gcp_iap"`

  - `bundle_id: string`

    The Bundle's identifier. Starts with `capp_`.

  - `created_at: string`

    Time the credential was created.

    format: date-time

  - `display_name: string`

    The credential's name. Always set.

  - `last_used_at: string or null`

    Time the credential was last sent. Null when it never was. It can trail the last use.

    format: date-time

  - `path_prefixes: array of string or null`

    The starts of the paths the credential is sent to. Empty when every path is allowed. Null when `read_only` is true.

  - `read_only: boolean`

    True when this API cannot update or delete the credential. A person changes it in claude.ai.

  - `updated_at: string`

    Time of the last change to the credential.

    format: date-time

### Errors

Any method can also return the general [HTTP errors](https://platform.claude.com/docs/en/api/errors?sdk=http).

Each code below is the value of `error.details.error_code` in the response body.

- `bundle_attachment_not_supported` (HTTP status 400)

  The Bundle has an attachment this API does not support editing, so the Bundle can be changed only in claude.ai.

- `bundle_on_call` (HTTP status 400)

  This Bundle is managed in claude.ai and can't be changed through the API.

- `cmek_not_ruled_out` (HTTP status 400)

  The request is not supported for an organization that may use customer-managed encryption keys.

- `cmek_operation_unsupported` (HTTP status 400)

  The request is not supported for an organization that uses customer-managed encryption keys.

- `credential_auth_required` (HTTP status 400)

  The update lets the credential match a request that it did not match before, or changes a setting in `auth`, and leaves the secret out.

- `credential_host_not_allowed` (HTTP status 400)

  The request includes a host that no credential may reach.

- `credential_host_restricted` (HTTP status 400)

  The organization has a network rule that blocks requests to a host in the request or requires approval for them.

- `credential_limit_exceeded` (HTTP status 400)

  The Bundle holds as many credentials as it can. Only a create returns this.

- `credential_read_only` (HTTP status 400)

  The credential is read-only: it is changed in claude.ai.

- `api_key_scope_missing` (HTTP status 403)

  The API key lacks the scope the request needs: `read:claude_tag` for a read, `write:claude_tag` for a change.

- `claude_tag_writes_not_enabled` (HTTP status 403)

  Changes through the Claude Tag API are not enabled for the organization.

- `compliance_configuration_restricted` (HTTP status 403)

  The organization's compliance configuration does not let Claude Tag store anything new.

- `organization_level_scoped_api_key_required` (HTTP status 403)

  The credential is not a scoped API key that is bound at the organization level.

- `remote_sessions_not_enabled` (HTTP status 403)

  Remote sessions are not enabled for the organization.

- `credential_already_exists` (HTTP status 409)

  Another credential of the Bundle has the same `allowed_hosts` and `path_prefixes`.

- `credential_host_in_use` (HTTP status 409)

  `allowed_hosts` covers a host that a read-only credential of the Bundle also covers.

- `slack_channel_set_up_settings_conflict` (HTTP status 409)

  The request set the channel up, and something else then changed the channel or removed it. Nothing of `settings` was stored.

### Example

```bash
curl https://api.anthropic.com/v1/organizations/claude_tag/bundles/$BUNDLE_ID/credentials/$CREDENTIAL_ID \
    -H 'Content-Type: application/json' \
    -H 'anthropic-version: 2026-10-21' \
    -H 'anthropic-beta: experimental-claude-tag-2026-10-21' \
    -H "Authorization: Bearer $ANTHROPIC_API_KEY" \
    -d '{
          "display_name": "Internal billing API"
        }'
```

#### Response (200)

```json
{
  "id": "apc_01SvpyRQK3nN6eH9uhRA7n1q",
  "allowed_hosts": [
    "api.example.com"
  ],
  "auth": {
    "headers": [
      {
        "name": "Authorization"
      }
    ],
    "type": "bearer"
  },
  "bundle_id": "capp_011CZkZjLP1cWxj5EtMmdgbq",
  "created_at": "2026-12-09T18:00:00Z",
  "display_name": "Internal billing API",
  "last_used_at": null,
  "path_prefixes": [
    "/api/v1/"
  ],
  "read_only": false,
  "type": "bundle_credential",
  "updated_at": "2026-12-09T18:00:00Z"
}
```

## Delete Bundle Credential

**DELETE** `/v1/organizations/claude_tag/bundles/{bundle_id}/credentials/{credential_id}`

Delete a credential and the access to hosts that it gave. Claude Tag stops sending it within about a minute. This does not revoke the secret at the service. You cannot undo a deletion.

### Path parameters

- `bundle_id: string`

  The Bundle's identifier, starting with `capp_`.

- `credential_id: string`

  The credential's identifier, starting with `apc_`.

### Headers

- `"anthropic-version": optional string`

  The version of the Claude API you want to use.

  Read more about versioning and our version history [here](https://platform.claude.com/docs/en/api/versioning?sdk=http).

- `"anthropic-beta": optional array of AnthropicBeta`

  This endpoint is in beta: requests must send `experimental-claude-tag-2026-10-21` in this header.

  - `string`

  - `"computer-use-2024-10-22"`

  - `"computer-use-2025-01-24"`

  - `"output-128k-2025-02-19"`

  - `"mcp-client-2025-04-04"`

  - `"mcp-client-2025-11-20"`

  - `"dev-full-thinking-2025-05-14"`

  - `"interleaved-thinking-2025-05-14"`

  - `"code-execution-2025-05-22"`

  - `"context-1m-2025-08-07"`

  - `"context-management-2025-06-27"`

  - `"model-context-window-exceeded-2025-08-26"`

  - `"fast-mode-2026-02-01"`

  - `"output-300k-2026-03-24"`

  - `"user-profiles-2026-03-24"`

  - `"user-profiles-2026-08-18"`

  - `"user-profiles-2026-09-04"`

  - `"advisor-tool-2026-03-01"`

  - `"managed-agents-2026-04-01"`

  - `"dreaming-2026-04-21"`

  - `"thinking-token-count-2026-05-13"`

  - `"server-side-fallback-2026-06-01"`

  - `"server-side-fallback-2026-07-01"`

  - `"fallback-credit-2026-06-01"`

  - `"fallback-credit-2026-07-01"`

  - `"agent-memory-2026-07-22"`

  - `"mid-conversation-tool-changes-2026-07-01"`

  - `"compact-2026-01-12"`

  - `"computer-use-2025-11-24"`

  - `"mcp-tunnels-2026-06-22"`

  - `"structured-outputs-2025-11-13"`

  - `"task-budgets-2026-03-13"`

  - `"thinking-display-updates-2026-08-18"`

  - `"mid-conversation-output-config-2026-07-01"`

  - `"thinking-binding-controls-2026-08-01"`

  - `"mid-conversation-system-clear-at-2026-08-21"`

  - `"compact-2026-09-04"`

  - `"inline-tools-2026-09-15"`

  - `"mcp-client-2026-09-15"`

  - `"ce-plugins-2026-09-01"`

  - `"spend-limit-reads-2026-09-26"`

  - `"telemetry-destinations-2026-08-11"`

  - `"webhooks-2026-10-07"`

  - `"admin-user-sign-out-2026-10-08"`

  - `"message-threads-2026-08-12"`

  - `"analytics-usage-cost-2026-08-24"`

  - `"experimental-claude-tag-2026-10-21"`

  - `"admin-ip-allowlist-2026-10-22"`

  - `"ce-claude-code-managed-settings-2026-10-06"`

  - `"ce-connectors-2026-09-16"`

  - `"ce-project-tags-2026-10-09"`

  - `"efs-2026-10-01"`

  - `"google-managed-data-controls-2026-09-01"`

  - `"mcp-client-2026-11-21"`

  - `"platform-efs-attestation-2026-11-05"`

  - `"resumption-2026-10-08"`

  - `"thinking-display-titles-2026-12-01"`

  - `"user-profiles-billing-2026-10-01"`

### Returns

- `BetaClaudeTagDeletedBundleCredential object`

  Confirms that a credential was deleted.

  - `type: "bundle_credential_deleted"`

  - `bundle_credential_id: string`

    The identifier the credential had.

### Errors

Any method can also return the general [HTTP errors](https://platform.claude.com/docs/en/api/errors?sdk=http).

Each code below is the value of `error.details.error_code` in the response body.

- `bundle_attachment_not_supported` (HTTP status 400)

  The Bundle has an attachment this API does not support editing, so the Bundle can be changed only in claude.ai.

- `bundle_on_call` (HTTP status 400)

  This Bundle is managed in claude.ai and can't be changed through the API.

- `credential_read_only` (HTTP status 400)

  The credential is read-only: it is changed in claude.ai.

- `api_key_scope_missing` (HTTP status 403)

  The API key lacks the scope the request needs: `read:claude_tag` for a read, `write:claude_tag` for a change.

- `claude_tag_credentials_not_enabled` (HTTP status 403)

  Bundle Credentials are not enabled for the organization. An organization owner can delete the credential in claude.ai.

- `claude_tag_writes_not_enabled` (HTTP status 403)

  Changes through the Claude Tag API are not enabled for the organization.

- `compliance_configuration_restricted` (HTTP status 403)

  The organization's compliance configuration does not let Claude Tag store anything new.

- `organization_level_scoped_api_key_required` (HTTP status 403)

  The credential is not a scoped API key that is bound at the organization level.

- `slack_channel_set_up_settings_conflict` (HTTP status 409)

  The request set the channel up, and something else then changed the channel or removed it. Nothing of `settings` was stored.

### Example

```bash
curl https://api.anthropic.com/v1/organizations/claude_tag/bundles/$BUNDLE_ID/credentials/$CREDENTIAL_ID \
    -X DELETE \
    -H 'anthropic-version: 2026-10-21' \
    -H 'anthropic-beta: experimental-claude-tag-2026-10-21' \
    -H "Authorization: Bearer $ANTHROPIC_API_KEY"
```

#### Response (200)

```json
{
  "bundle_credential_id": "bundle_credential_id",
  "type": "bundle_credential_deleted"
}
```

## Domain types

### Beta Claude Tag Bundle Credential

- `BetaClaudeTagBundleCredential object`

  A secret a Bundle holds for an outside service. Claude Tag adds it to the requests that a session sends to that service, and does not give it to the session.

  - `type: "bundle_credential"`

  - `id: string`

    The credential's identifier. Starts with `apc_`.

  - `allowed_hosts: array of string`

    The hosts the credential is sent to. An entry is a hostname, or `*.` followed by a domain, which covers the hosts under that domain and not the domain itself. Never empty.

  - `auth: BetaClaudeTagBundleCredentialAuth`

    How the credential authenticates.

    - `BetaClaudeTagBundleCredentialBearerAuth object`

      The credential sends fixed headers.

      - `type: "bearer"`

      - `headers: array of BetaClaudeTagBundleCredentialHeader`

        The headers it sends. Their values are never returned.

        - `name: string`

          The header's name.

    - `BetaClaudeTagBundleCredentialBasicAuth object`

      The credential sends a username and password by HTTP Basic authentication. Neither is returned.

      - `type: "basic"`

    - `BetaClaudeTagBundleCredentialAnthropicOIDCAuth object`

      A credential of the type `anthropic_oidc`, which is managed in claude.ai.

      - `type: "anthropic_oidc"`

    - `BetaClaudeTagBundleCredentialAWSSigV4Auth object`

      A credential of the type `aws_sigv4`, which is managed in claude.ai.

      - `type: "aws_sigv4"`

    - `BetaClaudeTagBundleCredentialBodyParamAuth object`

      A credential of the type `body_param`, which is managed in claude.ai.

      - `type: "body_param"`

    - `BetaClaudeTagBundleCredentialGCPServiceAccountKeyAuth object`

      An access token that Claude Tag gets with a Google Cloud service-account key.

      - `type: "gcp_service_account_key"`

      - `scope: string`

        The scope of its access tokens.

      - `subject: string or null`

        The email address of the Google Workspace user it acts as. Null when it acts as the service account.

    - `BetaClaudeTagBundleCredentialMCPOAuthAuth object`

      A credential of the type `mcp_oauth`, which is managed in claude.ai.

      - `type: "mcp_oauth"`

    - `BetaClaudeTagBundleCredentialOAuth2AuthorizationCodeAuth object`

      A credential of the type `oauth2_authorization_code`, which is managed in claude.ai.

      - `type: "oauth2_authorization_code"`

    - `BetaClaudeTagBundleCredentialOAuth2ClientCredentialsAuth object`

      A credential of the type `oauth2_client_credentials`, which is managed in claude.ai.

      - `type: "oauth2_client_credentials"`

    - `BetaClaudeTagBundleCredentialOAuth2JWTBearerAuth object`

      An access token that Claude Tag gets with a signed JWT (RFC 7523).

      - `type: "oauth2_jwt_bearer"`

      - `audience: string`

        The JWT's `aud` claim.

      - `issuer: string`

        The JWT's `iss` claim.

      - `jwt_lifetime_seconds: number`

        How many seconds each JWT is valid.

        format: int32

      - `scope: string or null`

        The JWT's `scope` claim. Null when it has none.

      - `subject: string or null`

        The JWT's `sub` claim. Null when it has none.

      - `token_endpoint: string`

        The URL that exchanges the JWT for an access token.

    - `BetaClaudeTagBundleCredentialGCPIAPAuth object`

      A credential of the type `gcp_iap`, which is managed in claude.ai.

      - `type: "gcp_iap"`

  - `bundle_id: string`

    The Bundle's identifier. Starts with `capp_`.

  - `created_at: string`

    Time the credential was created.

    format: date-time

  - `display_name: string`

    The credential's name. Always set.

  - `last_used_at: string or null`

    Time the credential was last sent. Null when it never was. It can trail the last use.

    format: date-time

  - `path_prefixes: array of string or null`

    The starts of the paths the credential is sent to. Empty when every path is allowed. Null when `read_only` is true.

  - `read_only: boolean`

    True when this API cannot update or delete the credential. A person changes it in claude.ai.

  - `updated_at: string`

    Time of the last change to the credential.

    format: date-time

### Beta Claude Tag Bundle Credential Anthropic OIDC Auth

- `BetaClaudeTagBundleCredentialAnthropicOIDCAuth object`

  A credential of the type `anthropic_oidc`, which is managed in claude.ai.

  - `type: "anthropic_oidc"`

### Beta Claude Tag Bundle Credential Auth

- `BetaClaudeTagBundleCredentialAuth = BetaClaudeTagBundleCredentialBearerAuth or BetaClaudeTagBundleCredentialBasicAuth or BetaClaudeTagBundleCredentialAnthropicOIDCAuth or 8 more`

  How a credential authenticates. A response can have a type that is not listed here.

  - `BetaClaudeTagBundleCredentialBearerAuth object`

    The credential sends fixed headers.

    - `type: "bearer"`

    - `headers: array of BetaClaudeTagBundleCredentialHeader`

      The headers it sends. Their values are never returned.

      - `name: string`

        The header's name.

  - `BetaClaudeTagBundleCredentialBasicAuth object`

    The credential sends a username and password by HTTP Basic authentication. Neither is returned.

    - `type: "basic"`

  - `BetaClaudeTagBundleCredentialAnthropicOIDCAuth object`

    A credential of the type `anthropic_oidc`, which is managed in claude.ai.

    - `type: "anthropic_oidc"`

  - `BetaClaudeTagBundleCredentialAWSSigV4Auth object`

    A credential of the type `aws_sigv4`, which is managed in claude.ai.

    - `type: "aws_sigv4"`

  - `BetaClaudeTagBundleCredentialBodyParamAuth object`

    A credential of the type `body_param`, which is managed in claude.ai.

    - `type: "body_param"`

  - `BetaClaudeTagBundleCredentialGCPServiceAccountKeyAuth object`

    An access token that Claude Tag gets with a Google Cloud service-account key.

    - `type: "gcp_service_account_key"`

    - `scope: string`

      The scope of its access tokens.

    - `subject: string or null`

      The email address of the Google Workspace user it acts as. Null when it acts as the service account.

  - `BetaClaudeTagBundleCredentialMCPOAuthAuth object`

    A credential of the type `mcp_oauth`, which is managed in claude.ai.

    - `type: "mcp_oauth"`

  - `BetaClaudeTagBundleCredentialOAuth2AuthorizationCodeAuth object`

    A credential of the type `oauth2_authorization_code`, which is managed in claude.ai.

    - `type: "oauth2_authorization_code"`

  - `BetaClaudeTagBundleCredentialOAuth2ClientCredentialsAuth object`

    A credential of the type `oauth2_client_credentials`, which is managed in claude.ai.

    - `type: "oauth2_client_credentials"`

  - `BetaClaudeTagBundleCredentialOAuth2JWTBearerAuth object`

    An access token that Claude Tag gets with a signed JWT (RFC 7523).

    - `type: "oauth2_jwt_bearer"`

    - `audience: string`

      The JWT's `aud` claim.

    - `issuer: string`

      The JWT's `iss` claim.

    - `jwt_lifetime_seconds: number`

      How many seconds each JWT is valid.

      format: int32

    - `scope: string or null`

      The JWT's `scope` claim. Null when it has none.

    - `subject: string or null`

      The JWT's `sub` claim. Null when it has none.

    - `token_endpoint: string`

      The URL that exchanges the JWT for an access token.

  - `BetaClaudeTagBundleCredentialGCPIAPAuth object`

    A credential of the type `gcp_iap`, which is managed in claude.ai.

    - `type: "gcp_iap"`

### Beta Claude Tag Bundle Credential Auth Param

- `BetaClaudeTagBundleCredentialAuthParam = BetaClaudeTagBundleCredentialBearerAuthParam or BetaClaudeTagBundleCredentialBasicAuthParam or BetaClaudeTagBundleCredentialGCPServiceAccountKeyAuthParam or BetaClaudeTagBundleCredentialOAuth2JWTBearerAuthParam`

  How the credential authenticates, with its secret.

  - `BetaClaudeTagBundleCredentialBearerAuthParam object`

    Send fixed headers. Each replaces a header of the same name that the session sent.

    - `type: "bearer"`

    - `headers: array of BetaClaudeTagBundleCredentialHeaderParam`

      The headers to send, 1 to 16.

      - `name: string`

        An HTTP header name, up to 128 bytes.

      - `value: string`

        The header's whole value, with any scheme, as in `Bearer sk_...`. Up to 8,192 bytes. Never returned.

  - `BetaClaudeTagBundleCredentialBasicAuthParam object`

    Send a username and password by HTTP Basic authentication.

    - `type: "basic"`

    - `password: string`

      The password, up to 8,192 bytes. It can be empty. Never returned.

    - `username: string`

      The username, 1 to 512 bytes. Never returned.

  - `BetaClaudeTagBundleCredentialGCPServiceAccountKeyAuthParam object`

    Send an access token that Claude Tag gets with a Google Cloud service-account key.

    - `type: "gcp_service_account_key"`

    - `key: string`

      The JSON key file of a Google Cloud service account. Never returned.

    - `scope: string`

      One or more OAuth scopes, separated by spaces.

    - `subject: optional string or null`

      The email address of the Google Workspace user to act as. Null acts as the service account.

  - `BetaClaudeTagBundleCredentialOAuth2JWTBearerAuthParam object`

    Send an access token that Claude Tag gets with a signed JWT (RFC 7523).

    - `type: "oauth2_jwt_bearer"`

    - `audience: string`

      The JWT's `aud` claim.

    - `issuer: string`

      The JWT's `iss` claim.

    - `private_key: string`

      An unencrypted RSA private key in PEM format. Never returned.

    - `token_endpoint: string`

      The HTTPS URL that exchanges the JWT for an access token.

    - `jwt_lifetime_seconds: optional number or null`

      How many seconds each JWT is valid, 1 to 3,600. Defaults to 300.

      format: int32

    - `scope: optional string or null`

      The JWT's `scope` claim. Null sends none.

    - `subject: optional string or null`

      The JWT's `sub` claim. Null sends none.

### Beta Claude Tag Bundle Credential Auth Update

- `BetaClaudeTagBundleCredentialAuthUpdate = BetaClaudeTagBundleCredentialBearerAuthParam or BetaClaudeTagBundleCredentialBasicAuthParam or BetaClaudeTagBundleCredentialGCPServiceAccountKeyAuthUpdate or BetaClaudeTagBundleCredentialOAuth2JWTBearerAuthUpdate`

  How the credential authenticates.

  - `BetaClaudeTagBundleCredentialBearerAuthParam object`

    Send fixed headers. Each replaces a header of the same name that the session sent.

    - `type: "bearer"`

    - `headers: array of BetaClaudeTagBundleCredentialHeaderParam`

      The headers to send, 1 to 16.

      - `name: string`

        An HTTP header name, up to 128 bytes.

      - `value: string`

        The header's whole value, with any scheme, as in `Bearer sk_...`. Up to 8,192 bytes. Never returned.

  - `BetaClaudeTagBundleCredentialBasicAuthParam object`

    Send a username and password by HTTP Basic authentication.

    - `type: "basic"`

    - `password: string`

      The password, up to 8,192 bytes. It can be empty. Never returned.

    - `username: string`

      The username, 1 to 512 bytes. Never returned.

  - `BetaClaudeTagBundleCredentialGCPServiceAccountKeyAuthUpdate object`

    Send an access token that Claude Tag gets with a Google Cloud service-account key. A field left out is unchanged.

    - `type: "gcp_service_account_key"`

    - `key: optional string`

      The JSON key file of a Google Cloud service account. Required when the update changes another field of `auth` or lets the credential match requests that it did not match before. Never returned.

    - `scope: optional string`

      One or more OAuth scopes, separated by spaces.

    - `subject: optional string or null`

      The email address of the Google Workspace user to act as. Null acts as the service account.

  - `BetaClaudeTagBundleCredentialOAuth2JWTBearerAuthUpdate object`

    Send an access token that Claude Tag gets with a signed JWT (RFC 7523). A field left out is unchanged.

    - `type: "oauth2_jwt_bearer"`

    - `audience: optional string`

      The JWT's `aud` claim.

    - `issuer: optional string`

      The JWT's `iss` claim.

    - `jwt_lifetime_seconds: optional number or null`

      How many seconds each JWT is valid, 1 to 3,600. Null resets it to 300.

      format: int32

    - `private_key: optional string`

      An unencrypted RSA private key in PEM format. Required when the update changes another field of `auth` or lets the credential match requests that it did not match before. A new key sent alone keeps the current `token_endpoint`, so check that URL first. Never returned.

    - `scope: optional string or null`

      The JWT's `scope` claim. Null sends none.

    - `subject: optional string or null`

      The JWT's `sub` claim. Null sends none.

    - `token_endpoint: optional string`

      The HTTPS URL that exchanges the JWT for an access token.

### Beta Claude Tag Bundle Credential AWS SigV4 Auth

- `BetaClaudeTagBundleCredentialAWSSigV4Auth object`

  A credential of the type `aws_sigv4`, which is managed in claude.ai.

  - `type: "aws_sigv4"`

### Beta Claude Tag Bundle Credential Basic Auth

- `BetaClaudeTagBundleCredentialBasicAuth object`

  The credential sends a username and password by HTTP Basic authentication. Neither is returned.

  - `type: "basic"`

### Beta Claude Tag Bundle Credential Basic Auth Param

- `BetaClaudeTagBundleCredentialBasicAuthParam object`

  Send a username and password by HTTP Basic authentication.

  - `type: "basic"`

  - `password: string`

    The password, up to 8,192 bytes. It can be empty. Never returned.

  - `username: string`

    The username, 1 to 512 bytes. Never returned.

### Beta Claude Tag Bundle Credential Bearer Auth

- `BetaClaudeTagBundleCredentialBearerAuth object`

  The credential sends fixed headers.

  - `type: "bearer"`

  - `headers: array of BetaClaudeTagBundleCredentialHeader`

    The headers it sends. Their values are never returned.

    - `name: string`

      The header's name.

### Beta Claude Tag Bundle Credential Bearer Auth Param

- `BetaClaudeTagBundleCredentialBearerAuthParam object`

  Send fixed headers. Each replaces a header of the same name that the session sent.

  - `type: "bearer"`

  - `headers: array of BetaClaudeTagBundleCredentialHeaderParam`

    The headers to send, 1 to 16.

    - `name: string`

      An HTTP header name, up to 128 bytes.

    - `value: string`

      The header's whole value, with any scheme, as in `Bearer sk_...`. Up to 8,192 bytes. Never returned.

### Beta Claude Tag Bundle Credential Body Param Auth

- `BetaClaudeTagBundleCredentialBodyParamAuth object`

  A credential of the type `body_param`, which is managed in claude.ai.

  - `type: "body_param"`

### Beta Claude Tag Bundle Credential GCP IAP Auth

- `BetaClaudeTagBundleCredentialGCPIAPAuth object`

  A credential of the type `gcp_iap`, which is managed in claude.ai.

  - `type: "gcp_iap"`

### Beta Claude Tag Bundle Credential GCP Service Account Key Auth

- `BetaClaudeTagBundleCredentialGCPServiceAccountKeyAuth object`

  An access token that Claude Tag gets with a Google Cloud service-account key.

  - `type: "gcp_service_account_key"`

  - `scope: string`

    The scope of its access tokens.

  - `subject: string or null`

    The email address of the Google Workspace user it acts as. Null when it acts as the service account.

### Beta Claude Tag Bundle Credential GCP Service Account Key Auth Param

- `BetaClaudeTagBundleCredentialGCPServiceAccountKeyAuthParam object`

  Send an access token that Claude Tag gets with a Google Cloud service-account key.

  - `type: "gcp_service_account_key"`

  - `key: string`

    The JSON key file of a Google Cloud service account. Never returned.

  - `scope: string`

    One or more OAuth scopes, separated by spaces.

  - `subject: optional string or null`

    The email address of the Google Workspace user to act as. Null acts as the service account.

### Beta Claude Tag Bundle Credential GCP Service Account Key Auth Update

- `BetaClaudeTagBundleCredentialGCPServiceAccountKeyAuthUpdate object`

  Send an access token that Claude Tag gets with a Google Cloud service-account key. A field left out is unchanged.

  - `type: "gcp_service_account_key"`

  - `key: optional string`

    The JSON key file of a Google Cloud service account. Required when the update changes another field of `auth` or lets the credential match requests that it did not match before. Never returned.

  - `scope: optional string`

    One or more OAuth scopes, separated by spaces.

  - `subject: optional string or null`

    The email address of the Google Workspace user to act as. Null acts as the service account.

### Beta Claude Tag Bundle Credential Header

- `BetaClaudeTagBundleCredentialHeader object`

  A header a credential sends.

  - `name: string`

    The header's name.

### Beta Claude Tag Bundle Credential Header Param

- `BetaClaudeTagBundleCredentialHeaderParam object`

  A header for a credential to send.

  - `name: string`

    An HTTP header name, up to 128 bytes.

  - `value: string`

    The header's whole value, with any scheme, as in `Bearer sk_...`. Up to 8,192 bytes. Never returned.

### Beta Claude Tag Bundle Credential MCP OAuth Auth

- `BetaClaudeTagBundleCredentialMCPOAuthAuth object`

  A credential of the type `mcp_oauth`, which is managed in claude.ai.

  - `type: "mcp_oauth"`

### Beta Claude Tag Bundle Credential OAuth2 Authorization Code Auth

- `BetaClaudeTagBundleCredentialOAuth2AuthorizationCodeAuth object`

  A credential of the type `oauth2_authorization_code`, which is managed in claude.ai.

  - `type: "oauth2_authorization_code"`

### Beta Claude Tag Bundle Credential OAuth2 Client Credentials Auth

- `BetaClaudeTagBundleCredentialOAuth2ClientCredentialsAuth object`

  A credential of the type `oauth2_client_credentials`, which is managed in claude.ai.

  - `type: "oauth2_client_credentials"`

### Beta Claude Tag Bundle Credential OAuth2 JWT Bearer Auth

- `BetaClaudeTagBundleCredentialOAuth2JWTBearerAuth object`

  An access token that Claude Tag gets with a signed JWT (RFC 7523).

  - `type: "oauth2_jwt_bearer"`

  - `audience: string`

    The JWT's `aud` claim.

  - `issuer: string`

    The JWT's `iss` claim.

  - `jwt_lifetime_seconds: number`

    How many seconds each JWT is valid.

    format: int32

  - `scope: string or null`

    The JWT's `scope` claim. Null when it has none.

  - `subject: string or null`

    The JWT's `sub` claim. Null when it has none.

  - `token_endpoint: string`

    The URL that exchanges the JWT for an access token.

### Beta Claude Tag Bundle Credential OAuth2 JWT Bearer Auth Param

- `BetaClaudeTagBundleCredentialOAuth2JWTBearerAuthParam object`

  Send an access token that Claude Tag gets with a signed JWT (RFC 7523).

  - `type: "oauth2_jwt_bearer"`

  - `audience: string`

    The JWT's `aud` claim.

  - `issuer: string`

    The JWT's `iss` claim.

  - `private_key: string`

    An unencrypted RSA private key in PEM format. Never returned.

  - `token_endpoint: string`

    The HTTPS URL that exchanges the JWT for an access token.

  - `jwt_lifetime_seconds: optional number or null`

    How many seconds each JWT is valid, 1 to 3,600. Defaults to 300.

    format: int32

  - `scope: optional string or null`

    The JWT's `scope` claim. Null sends none.

  - `subject: optional string or null`

    The JWT's `sub` claim. Null sends none.

### Beta Claude Tag Bundle Credential OAuth2 JWT Bearer Auth Update

- `BetaClaudeTagBundleCredentialOAuth2JWTBearerAuthUpdate object`

  Send an access token that Claude Tag gets with a signed JWT (RFC 7523). A field left out is unchanged.

  - `type: "oauth2_jwt_bearer"`

  - `audience: optional string`

    The JWT's `aud` claim.

  - `issuer: optional string`

    The JWT's `iss` claim.

  - `jwt_lifetime_seconds: optional number or null`

    How many seconds each JWT is valid, 1 to 3,600. Null resets it to 300.

    format: int32

  - `private_key: optional string`

    An unencrypted RSA private key in PEM format. Required when the update changes another field of `auth` or lets the credential match requests that it did not match before. A new key sent alone keeps the current `token_endpoint`, so check that URL first. Never returned.

  - `scope: optional string or null`

    The JWT's `scope` claim. Null sends none.

  - `subject: optional string or null`

    The JWT's `sub` claim. Null sends none.

  - `token_endpoint: optional string`

    The HTTPS URL that exchanges the JWT for an access token.

### Beta Claude Tag Deleted Bundle Credential

- `BetaClaudeTagDeletedBundleCredential object`

  Confirms that a credential was deleted.

  - `type: "bundle_credential_deleted"`

  - `bundle_credential_id: string`

    The identifier the credential had.