---
title: Data Controls
url: https://platform.claude.com/docs/en/api/beta/user_profiles/providers/google/data_controls
---

# Data Controls

## Get Google-Managed Data Controls

**GET** `/v1/user_profiles/{user_profile_id}/providers/google/data_controls`

Get the profile's encryption keys and storage buckets for Claude on Google Cloud's Agent Platform, with each region's status.

### Path parameters

- `user_profile_id: string`

  The ID of the user profile whose Google-managed data controls to retrieve (`uprof_...`).

### Headers

- `"anthropic-version": optional string`

  The version of the Claude API you want to use.

  Read more about versioning and our version history [here](https://platform.claude.com/docs/en/api/versioning?sdk=http).

- `"anthropic-beta": optional array of AnthropicBeta`

  This endpoint is in beta: requests must send `google-managed-data-controls-2026-09-01` in this header.

  - `string`

  - `"computer-use-2024-10-22"`

  - `"computer-use-2025-01-24"`

  - `"output-128k-2025-02-19"`

  - `"mcp-client-2025-04-04"`

  - `"mcp-client-2025-11-20"`

  - `"dev-full-thinking-2025-05-14"`

  - `"interleaved-thinking-2025-05-14"`

  - `"code-execution-2025-05-22"`

  - `"context-1m-2025-08-07"`

  - `"context-management-2025-06-27"`

  - `"model-context-window-exceeded-2025-08-26"`

  - `"fast-mode-2026-02-01"`

  - `"output-300k-2026-03-24"`

  - `"user-profiles-2026-03-24"`

  - `"user-profiles-2026-08-18"`

  - `"user-profiles-2026-09-04"`

  - `"advisor-tool-2026-03-01"`

  - `"managed-agents-2026-04-01"`

  - `"dreaming-2026-04-21"`

  - `"thinking-token-count-2026-05-13"`

  - `"server-side-fallback-2026-06-01"`

  - `"server-side-fallback-2026-07-01"`

  - `"fallback-credit-2026-06-01"`

  - `"fallback-credit-2026-07-01"`

  - `"agent-memory-2026-07-22"`

  - `"mid-conversation-tool-changes-2026-07-01"`

  - `"compact-2026-01-12"`

  - `"computer-use-2025-11-24"`

  - `"mcp-tunnels-2026-06-22"`

  - `"structured-outputs-2025-11-13"`

  - `"task-budgets-2026-03-13"`

  - `"thinking-display-updates-2026-08-18"`

  - `"mid-conversation-output-config-2026-07-01"`

  - `"thinking-binding-controls-2026-08-01"`

  - `"mid-conversation-system-clear-at-2026-08-21"`

  - `"compact-2026-09-04"`

  - `"inline-tools-2026-09-15"`

  - `"mcp-client-2026-09-15"`

  - `"ce-plugins-2026-09-01"`

  - `"spend-limit-reads-2026-09-26"`

  - `"telemetry-destinations-2026-08-11"`

  - `"webhooks-2026-10-07"`

  - `"admin-user-sign-out-2026-10-08"`

  - `"message-threads-2026-08-12"`

  - `"analytics-usage-cost-2026-08-24"`

  - `"experimental-claude-tag-2026-10-21"`

  - `"admin-ip-allowlist-2026-10-22"`

  - `"ce-claude-code-managed-settings-2026-10-06"`

  - `"ce-connectors-2026-09-16"`

  - `"ce-project-tags-2026-10-09"`

  - `"efs-2026-10-01"`

  - `"google-managed-data-controls-2026-09-01"`

  - `"mcp-client-2026-11-21"`

  - `"platform-efs-attestation-2026-11-05"`

  - `"resumption-2026-10-08"`

  - `"thinking-display-titles-2026-12-01"`

  - `"user-profiles-billing-2026-10-01"`

- `"anthropic-workspace-id": optional string`

  Optional header to select the Workspace for this request. The value is a Workspace ID (for example, `wrkspc_011CZkZaBF1tNoB5wlCeusgy`).

  Only needed for credentials that can act on more than one Workspace. A credential that belongs to a specific Workspace may omit it; if sent, it must match that Workspace.

### Returns

- `BetaGoogleManagedDataControls object`

  A user profile's encryption key and storage bucket settings for Claude on Google Cloud's Agent Platform. Every user profile has one of these objects. You can read and update it, but not create or delete it. Keys and buckets are set for each region. A request's region depends on the Google endpoint it is sent to: `us` is the US multi-region endpoint and the regional endpoint of every location whose name starts with `us-`, `eu` is the EU multi-region endpoint and the regional endpoint of every location whose name starts with `europe-`, `sg` is the `asia-southeast1` regional endpoint, and `global` is the global endpoint, wherever Google serves the request. Anthropic may add regions.

  - `type: "google_managed_data_controls"`

    Object type. Always `google_managed_data_controls`.

  - `bucket_label_value: string`

    The label value that every bucket set up for this profile must have. It never changes.

  - `cmek: BetaGoogleManagedCMEKControl`

    The customer-managed encryption key control: the key in the end customer's Google Cloud KMS that is set for each region.

    - `BetaGoogleManagedCMEKDisabled object`

      The control is off and has no keys.

      - `type: "disabled"`

      - `retired_keys: array of BetaGoogleManagedRetiredKey`

        Keys that a region has retired, earliest `expires_at` first.

        - `expires_at: string`

          When this entry is removed, in RFC 3339 format.

          format: date-time

        - `external_key_id: string`

          The ID of the retired External Key (`ekey_...`).

        - `region: string`

          The code of the region that retired the key.

    - `BetaGoogleManagedCMEKEnabled object`

      The control is on and has a key for at least one region.

      - `type: "enabled"`

      - `external_key_ids: map[string]`

        The ID of the External Key configured for each region (`ekey_...`), keyed by region code. A region with no key is left out.

      - `retired_keys: array of BetaGoogleManagedRetiredKey`

        Keys that a region has retired, earliest `expires_at` first.

        - `expires_at: string`

          When this entry is removed, in RFC 3339 format.

          format: date-time

        - `external_key_id: string`

          The ID of the retired External Key (`ekey_...`).

        - `region: string`

          The code of the region that retired the key.

      - `status: map[BetaGoogleManagedCMEKRegionStatus]`

        Each region's status for the control, keyed by region code. A region that your organization is not offered may have no entry, and Anthropic may add regions.

        - `BetaGoogleManagedCMEKRegionNotConfigured object`

          No key is set for this region.

          - `type: "not_configured"`

          - `effective_external_key_id: string or null`

            The ID of the External Key that the region applies now (`ekey_...`). While a replacement key is `pending` or `failed`, this is the previous key. `null` when the region applies no key.

        - `BetaGoogleManagedCMEKRegionPending object`

          The region is validating the configured key, or the key has passed validation and the region has not started to apply it.

          - `type: "pending"`

          - `effective_external_key_id: string or null`

            The ID of the External Key that the region applies now (`ekey_...`). While a replacement key is `pending` or `failed`, this is the previous key. `null` when the region applies no key.

          - `error: string or null`

            Why the latest validation attempt failed. `null` when no attempt has failed.

        - `BetaGoogleManagedCMEKRegionActive object`

          The configured key passed validation, and the region applies it.

          - `type: "active"`

          - `effective_external_key_id: string or null`

            The ID of the External Key that the region applies now (`ekey_...`). While a replacement key is `pending` or `failed`, this is the previous key. `null` when the region applies no key.

          - `error: string or null`

            Why Google Cloud KMS refused the region's latest use of the key. `null` when the region has no refusal to report. A `null` does not mean that the key works.

          - `last_checked_at: string or null`

            When the region last got a successful answer from Google Cloud KMS for the key, in RFC 3339 format. `null` when it has none to report.

            format: date-time

          - `validated_at: string`

            When the status last became `active`, in RFC 3339 format.

            format: date-time

        - `BetaGoogleManagedCMEKRegionFailed object`

          The region stopped retrying validation before the configured key passed. To restart validation, send the region a key again. It can be the same key.

          - `type: "failed"`

          - `effective_external_key_id: string or null`

            The ID of the External Key that the region applies now (`ekey_...`). While a replacement key is `pending` or `failed`, this is the previous key. `null` when the region applies no key.

          - `error: string`

            Why the region cannot use the configured key.

        - `BetaGoogleManagedCMEKRegionSuspended object`

          Anthropic has withdrawn or paused its approval of customer-managed keys for this profile, so the region does not apply the control.

          - `type: "suspended"`

          - `effective_external_key_id: string or null`

            The ID of the External Key that the region applies now (`ekey_...`). While a replacement key is `pending` or `failed`, this is the previous key. `null` when the region applies no key.

  - `storage: BetaGoogleManagedStorageControl`

    The customer-owned storage control: the end customer's Cloud Storage bucket that is set for each region.

    - `BetaGoogleManagedStorageDisabled object`

      The control is off and has no buckets.

      - `type: "disabled"`

      - `retired_buckets: array of BetaGoogleManagedRetiredBucket`

        Buckets that a region has retired, earliest `expires_at` first.

        - `bucket_name: string`

          The bucket's Cloud Storage name.

        - `expires_at: string`

          When this entry is removed, in RFC 3339 format.

          format: date-time

        - `project_number: string`

          The number of the Google Cloud project that holds the bucket, in decimal.

        - `region: string`

          The code of the region that retired the bucket.

    - `BetaGoogleManagedStorageEnabled object`

      The control is on and has a bucket for at least one region.

      - `type: "enabled"`

      - `buckets: map[BetaGoogleManagedStorageBucket]`

        The bucket configured for each region, keyed by region code. A region with no bucket is left out.

        - `bucket_name: string`

          The bucket's Cloud Storage name.

        - `kms_key_name: string or null`

          The resource name of the Cloud KMS key that the bucket encrypts objects under by default. `null` until the region has confirmed the bucket, and when the bucket has no default key.

        - `location: string or null`

          The bucket's location, as Cloud Storage reports it. `null` until the region has confirmed the bucket.

        - `project_id: string or null`

          The ID of the project that holds the bucket. `null` until the region has confirmed the bucket.

        - `project_number: string`

          The number of the Google Cloud project that holds the bucket, in decimal.

      - `retired_buckets: array of BetaGoogleManagedRetiredBucket`

        Buckets that a region has retired, earliest `expires_at` first.

        - `bucket_name: string`

          The bucket's Cloud Storage name.

        - `expires_at: string`

          When this entry is removed, in RFC 3339 format.

          format: date-time

        - `project_number: string`

          The number of the Google Cloud project that holds the bucket, in decimal.

        - `region: string`

          The code of the region that retired the bucket.

      - `status: map[BetaGoogleManagedStorageRegionStatus]`

        Each region's status for the control, keyed by region code. A region that your organization is not offered may have no entry, and Anthropic may add regions.

        - `BetaGoogleManagedStorageRegionNotConfigured object`

          No bucket is set for this region.

          - `type: "not_configured"`

          - `effective_bucket: BetaGoogleManagedBucketReference or null`

            The bucket that the region applies now. While a replacement bucket is `pending` or `failed`, this is the previous bucket. `null` when the region applies no bucket.

            - `bucket_name: string`

              The bucket's Cloud Storage name.

            - `project_number: string`

              The number of the Google Cloud project that holds the bucket, in decimal.

        - `BetaGoogleManagedStorageRegionPending object`

          The region is verifying the configured bucket.

          - `type: "pending"`

          - `effective_bucket: BetaGoogleManagedBucketReference or null`

            The bucket that the region applies now. While a replacement bucket is `pending` or `failed`, this is the previous bucket. `null` when the region applies no bucket.

          - `failed_checks: array of BetaGoogleManagedStorageFailedCheck`

            The checks that the latest reported verification attempt failed. Empty when none has failed.

            - `check: "label_mismatch" or "location_mismatch" or "encryption" or 8 more`

              Which check failed, such as `label_mismatch` or `grant_mismatch`. Anthropic may add values.

              - `"label_mismatch"`

              - `"location_mismatch"`

              - `"encryption"`

              - `"versioning"`

              - `"bucket_settings"`

              - `"lifecycle_rules"`

              - `"deletion_policy"`

              - `"grant_mismatch"`

              - `"kms_key_refused"`

              - `"probe_failed"`

              - `"project_not_verified"`

            - `message: string`

              What failed and, where the end customer can fix it, what to change.

            - `role: "ingest" or "read" or "maintenance" or 2 more or null`

              On a check about one of the accounts that Anthropic uses to reach the bucket, that account's kind of access, such as `ingest`. `null` on any other check. Anthropic may add values.

              - `"ingest"`

              - `"read"`

              - `"maintenance"`

              - `"media_erasure"`

              - `"verify"`

        - `BetaGoogleManagedStorageRegionActive object`

          The configured bucket passed verification, and the region applies it.

          - `type: "active"`

          - `effective_bucket: BetaGoogleManagedBucketReference or null`

            The bucket that the region applies now. While a replacement bucket is `pending` or `failed`, this is the previous bucket. `null` when the region applies no bucket.

          - `failed_checks: array of BetaGoogleManagedStorageFailedCheck`

            The checks that the latest reported daily verification failed. Empty when it passed.

            - `check: "label_mismatch" or "location_mismatch" or "encryption" or 8 more`

              Which check failed, such as `label_mismatch` or `grant_mismatch`. Anthropic may add values.

            - `message: string`

              What failed and, where the end customer can fix it, what to change.

            - `role: "ingest" or "read" or "maintenance" or 2 more or null`

              On a check about one of the accounts that Anthropic uses to reach the bucket, that account's kind of access, such as `ingest`. `null` on any other check. Anthropic may add values.

          - `validated_at: string`

            When the status last became `active`, in RFC 3339 format.

            format: date-time

        - `BetaGoogleManagedStorageRegionFailed object`

          The region stopped retrying verification before the configured bucket passed. To restart verification, send the region a bucket again. It can be the same bucket.

          - `type: "failed"`

          - `effective_bucket: BetaGoogleManagedBucketReference or null`

            The bucket that the region applies now. While a replacement bucket is `pending` or `failed`, this is the previous bucket. `null` when the region applies no bucket.

          - `failed_checks: array of BetaGoogleManagedStorageFailedCheck`

            The checks that the last reported verification attempt failed.

            - `check: "label_mismatch" or "location_mismatch" or "encryption" or 8 more`

              Which check failed, such as `label_mismatch` or `grant_mismatch`. Anthropic may add values.

            - `message: string`

              What failed and, where the end customer can fix it, what to change.

            - `role: "ingest" or "read" or "maintenance" or 2 more or null`

              On a check about one of the accounts that Anthropic uses to reach the bucket, that account's kind of access, such as `ingest`. `null` on any other check. Anthropic may add values.

        - `BetaGoogleManagedStorageRegionSuspended object`

          Anthropic has withdrawn or paused its approval of customer-owned storage for this profile, so the region does not apply the control.

          - `type: "suspended"`

          - `effective_bucket: BetaGoogleManagedBucketReference or null`

            The bucket that the region applies now. While a replacement bucket is `pending` or `failed`, this is the previous bucket. `null` when the region applies no bucket.

  - `updated_at: string`

    When an update last changed a control, or a region's status last changed, in RFC 3339 format. A region that starts or stops reading `suspended`, a change to `last_checked_at` alone, and the removal of a retired entry do not count.

    format: date-time

  - `user_profile_id: string`

    The ID of the user profile that these controls belong to (`uprof_...`).

### Example

```bash
curl https://api.anthropic.com/v1/user_profiles/$USER_PROFILE_ID/providers/google/data_controls \
    -H 'anthropic-version: 2026-10-21' \
    -H 'anthropic-beta: user-profiles-2026-09-04,google-managed-data-controls-2026-09-01' \
    -H "Authorization: Bearer $ANTHROPIC_API_KEY"
```

#### Response (200)

```json
{
  "bucket_label_value": "2f6d8c3a-91b4-4e57-8a0c-d5e1f7b3a924",
  "cmek": {
    "retired_keys": [
      {
        "expires_at": "2026-09-29T09:14:03Z",
        "external_key_id": "ekey_01SDCCSbTxrXDpWc1phhtcfK",
        "region": "us"
      }
    ],
    "type": "disabled"
  },
  "storage": {
    "retired_buckets": [],
    "type": "disabled"
  },
  "type": "google_managed_data_controls",
  "updated_at": "2026-08-30T09:14:03Z",
  "user_profile_id": "uprof_011CZkZCu8hGbp5mYRQgUmz9"
}
```

## Update Google-Managed Data Controls

**POST** `/v1/user_profiles/{user_profile_id}/providers/google/data_controls`

Turn a control on or off, or change the key or bucket set for a region. Controls and regions that you leave out stay as they are.

### Path parameters

- `user_profile_id: string`

  The ID of the user profile whose Google-managed data controls to update (`uprof_...`).

### Headers

- `"anthropic-version": optional string`

  The version of the Claude API you want to use.

  Read more about versioning and our version history [here](https://platform.claude.com/docs/en/api/versioning?sdk=http).

- `"anthropic-beta": optional array of AnthropicBeta`

  This endpoint is in beta: requests must send `google-managed-data-controls-2026-09-01` in this header.

  - `string`

  - `"computer-use-2024-10-22"`

  - `"computer-use-2025-01-24"`

  - `"output-128k-2025-02-19"`

  - `"mcp-client-2025-04-04"`

  - `"mcp-client-2025-11-20"`

  - `"dev-full-thinking-2025-05-14"`

  - `"interleaved-thinking-2025-05-14"`

  - `"code-execution-2025-05-22"`

  - `"context-1m-2025-08-07"`

  - `"context-management-2025-06-27"`

  - `"model-context-window-exceeded-2025-08-26"`

  - `"fast-mode-2026-02-01"`

  - `"output-300k-2026-03-24"`

  - `"user-profiles-2026-03-24"`

  - `"user-profiles-2026-08-18"`

  - `"user-profiles-2026-09-04"`

  - `"advisor-tool-2026-03-01"`

  - `"managed-agents-2026-04-01"`

  - `"dreaming-2026-04-21"`

  - `"thinking-token-count-2026-05-13"`

  - `"server-side-fallback-2026-06-01"`

  - `"server-side-fallback-2026-07-01"`

  - `"fallback-credit-2026-06-01"`

  - `"fallback-credit-2026-07-01"`

  - `"agent-memory-2026-07-22"`

  - `"mid-conversation-tool-changes-2026-07-01"`

  - `"compact-2026-01-12"`

  - `"computer-use-2025-11-24"`

  - `"mcp-tunnels-2026-06-22"`

  - `"structured-outputs-2025-11-13"`

  - `"task-budgets-2026-03-13"`

  - `"thinking-display-updates-2026-08-18"`

  - `"mid-conversation-output-config-2026-07-01"`

  - `"thinking-binding-controls-2026-08-01"`

  - `"mid-conversation-system-clear-at-2026-08-21"`

  - `"compact-2026-09-04"`

  - `"inline-tools-2026-09-15"`

  - `"mcp-client-2026-09-15"`

  - `"ce-plugins-2026-09-01"`

  - `"spend-limit-reads-2026-09-26"`

  - `"telemetry-destinations-2026-08-11"`

  - `"webhooks-2026-10-07"`

  - `"admin-user-sign-out-2026-10-08"`

  - `"message-threads-2026-08-12"`

  - `"analytics-usage-cost-2026-08-24"`

  - `"experimental-claude-tag-2026-10-21"`

  - `"admin-ip-allowlist-2026-10-22"`

  - `"ce-claude-code-managed-settings-2026-10-06"`

  - `"ce-connectors-2026-09-16"`

  - `"ce-project-tags-2026-10-09"`

  - `"efs-2026-10-01"`

  - `"google-managed-data-controls-2026-09-01"`

  - `"mcp-client-2026-11-21"`

  - `"platform-efs-attestation-2026-11-05"`

  - `"resumption-2026-10-08"`

  - `"thinking-display-titles-2026-12-01"`

  - `"user-profiles-billing-2026-10-01"`

- `"anthropic-workspace-id": optional string`

  Optional header to select the Workspace for this request. The value is a Workspace ID (for example, `wrkspc_011CZkZaBF1tNoB5wlCeusgy`).

  Only needed for credentials that can act on more than one Workspace. A credential that belongs to a specific Workspace may omit it; if sent, it must match that Workspace.

### Body parameters

- `cmek: optional BetaGoogleManagedCMEKControlParams`

  The customer-managed encryption key control. Leave it out to keep the control as it is. Send `cmek`, `storage`, or both.

  - `BetaGoogleManagedCMEKDisabledParams object`

    Turns the control off and removes every region's key.

    - `type: "disabled"`

  - `BetaGoogleManagedCMEKEnabledParams object`

    Turns the control on, or changes its keys while it is on.

    - `type: "enabled"`

    - `external_key_ids: optional map[string] or null`

      The External Key to use in each region, keyed by region code, such as `us` or `eu`. An External Key ID (`ekey_...`) sets that region's key, `null` removes it, and a region you leave out keeps its key. While the control is on, at least one region must have a key.

- `storage: optional BetaGoogleManagedStorageControlParams`

  The customer-owned storage control. Leave it out to keep the control as it is. Send `cmek`, `storage`, or both.

  - `BetaGoogleManagedStorageDisabledParams object`

    Turns the control off and removes every region's bucket.

    - `type: "disabled"`

  - `BetaGoogleManagedStorageEnabledParams object`

    Turns the control on, or changes its buckets while it is on.

    - `type: "enabled"`

    - `buckets: optional map[BetaGoogleManagedBucketReference]`

      The bucket to use in each region, keyed by region code, such as `us` or `eu`. An object with `project_number` and `bucket_name` sets that region's bucket, `null` removes it, and a region you leave out keeps its bucket. A bucket can serve only one region. While the control is on, at least one region must have a bucket.

      - `bucket_name: string`

        The bucket's Cloud Storage name.

      - `project_number: string`

        The number of the Google Cloud project that holds the bucket, in decimal.

### Returns

- `BetaGoogleManagedDataControls object`

  A user profile's encryption key and storage bucket settings for Claude on Google Cloud's Agent Platform. Every user profile has one of these objects. You can read and update it, but not create or delete it. Keys and buckets are set for each region. A request's region depends on the Google endpoint it is sent to: `us` is the US multi-region endpoint and the regional endpoint of every location whose name starts with `us-`, `eu` is the EU multi-region endpoint and the regional endpoint of every location whose name starts with `europe-`, `sg` is the `asia-southeast1` regional endpoint, and `global` is the global endpoint, wherever Google serves the request. Anthropic may add regions.

  - `type: "google_managed_data_controls"`

    Object type. Always `google_managed_data_controls`.

  - `bucket_label_value: string`

    The label value that every bucket set up for this profile must have. It never changes.

  - `cmek: BetaGoogleManagedCMEKControl`

    The customer-managed encryption key control: the key in the end customer's Google Cloud KMS that is set for each region.

    - `BetaGoogleManagedCMEKDisabled object`

      The control is off and has no keys.

      - `type: "disabled"`

      - `retired_keys: array of BetaGoogleManagedRetiredKey`

        Keys that a region has retired, earliest `expires_at` first.

        - `expires_at: string`

          When this entry is removed, in RFC 3339 format.

          format: date-time

        - `external_key_id: string`

          The ID of the retired External Key (`ekey_...`).

        - `region: string`

          The code of the region that retired the key.

    - `BetaGoogleManagedCMEKEnabled object`

      The control is on and has a key for at least one region.

      - `type: "enabled"`

      - `external_key_ids: map[string]`

        The ID of the External Key configured for each region (`ekey_...`), keyed by region code. A region with no key is left out.

      - `retired_keys: array of BetaGoogleManagedRetiredKey`

        Keys that a region has retired, earliest `expires_at` first.

        - `expires_at: string`

          When this entry is removed, in RFC 3339 format.

          format: date-time

        - `external_key_id: string`

          The ID of the retired External Key (`ekey_...`).

        - `region: string`

          The code of the region that retired the key.

      - `status: map[BetaGoogleManagedCMEKRegionStatus]`

        Each region's status for the control, keyed by region code. A region that your organization is not offered may have no entry, and Anthropic may add regions.

        - `BetaGoogleManagedCMEKRegionNotConfigured object`

          No key is set for this region.

          - `type: "not_configured"`

          - `effective_external_key_id: string or null`

            The ID of the External Key that the region applies now (`ekey_...`). While a replacement key is `pending` or `failed`, this is the previous key. `null` when the region applies no key.

        - `BetaGoogleManagedCMEKRegionPending object`

          The region is validating the configured key, or the key has passed validation and the region has not started to apply it.

          - `type: "pending"`

          - `effective_external_key_id: string or null`

            The ID of the External Key that the region applies now (`ekey_...`). While a replacement key is `pending` or `failed`, this is the previous key. `null` when the region applies no key.

          - `error: string or null`

            Why the latest validation attempt failed. `null` when no attempt has failed.

        - `BetaGoogleManagedCMEKRegionActive object`

          The configured key passed validation, and the region applies it.

          - `type: "active"`

          - `effective_external_key_id: string or null`

            The ID of the External Key that the region applies now (`ekey_...`). While a replacement key is `pending` or `failed`, this is the previous key. `null` when the region applies no key.

          - `error: string or null`

            Why Google Cloud KMS refused the region's latest use of the key. `null` when the region has no refusal to report. A `null` does not mean that the key works.

          - `last_checked_at: string or null`

            When the region last got a successful answer from Google Cloud KMS for the key, in RFC 3339 format. `null` when it has none to report.

            format: date-time

          - `validated_at: string`

            When the status last became `active`, in RFC 3339 format.

            format: date-time

        - `BetaGoogleManagedCMEKRegionFailed object`

          The region stopped retrying validation before the configured key passed. To restart validation, send the region a key again. It can be the same key.

          - `type: "failed"`

          - `effective_external_key_id: string or null`

            The ID of the External Key that the region applies now (`ekey_...`). While a replacement key is `pending` or `failed`, this is the previous key. `null` when the region applies no key.

          - `error: string`

            Why the region cannot use the configured key.

        - `BetaGoogleManagedCMEKRegionSuspended object`

          Anthropic has withdrawn or paused its approval of customer-managed keys for this profile, so the region does not apply the control.

          - `type: "suspended"`

          - `effective_external_key_id: string or null`

            The ID of the External Key that the region applies now (`ekey_...`). While a replacement key is `pending` or `failed`, this is the previous key. `null` when the region applies no key.

  - `storage: BetaGoogleManagedStorageControl`

    The customer-owned storage control: the end customer's Cloud Storage bucket that is set for each region.

    - `BetaGoogleManagedStorageDisabled object`

      The control is off and has no buckets.

      - `type: "disabled"`

      - `retired_buckets: array of BetaGoogleManagedRetiredBucket`

        Buckets that a region has retired, earliest `expires_at` first.

        - `bucket_name: string`

          The bucket's Cloud Storage name.

        - `expires_at: string`

          When this entry is removed, in RFC 3339 format.

          format: date-time

        - `project_number: string`

          The number of the Google Cloud project that holds the bucket, in decimal.

        - `region: string`

          The code of the region that retired the bucket.

    - `BetaGoogleManagedStorageEnabled object`

      The control is on and has a bucket for at least one region.

      - `type: "enabled"`

      - `buckets: map[BetaGoogleManagedStorageBucket]`

        The bucket configured for each region, keyed by region code. A region with no bucket is left out.

        - `bucket_name: string`

          The bucket's Cloud Storage name.

        - `kms_key_name: string or null`

          The resource name of the Cloud KMS key that the bucket encrypts objects under by default. `null` until the region has confirmed the bucket, and when the bucket has no default key.

        - `location: string or null`

          The bucket's location, as Cloud Storage reports it. `null` until the region has confirmed the bucket.

        - `project_id: string or null`

          The ID of the project that holds the bucket. `null` until the region has confirmed the bucket.

        - `project_number: string`

          The number of the Google Cloud project that holds the bucket, in decimal.

      - `retired_buckets: array of BetaGoogleManagedRetiredBucket`

        Buckets that a region has retired, earliest `expires_at` first.

        - `bucket_name: string`

          The bucket's Cloud Storage name.

        - `expires_at: string`

          When this entry is removed, in RFC 3339 format.

          format: date-time

        - `project_number: string`

          The number of the Google Cloud project that holds the bucket, in decimal.

        - `region: string`

          The code of the region that retired the bucket.

      - `status: map[BetaGoogleManagedStorageRegionStatus]`

        Each region's status for the control, keyed by region code. A region that your organization is not offered may have no entry, and Anthropic may add regions.

        - `BetaGoogleManagedStorageRegionNotConfigured object`

          No bucket is set for this region.

          - `type: "not_configured"`

          - `effective_bucket: BetaGoogleManagedBucketReference or null`

            The bucket that the region applies now. While a replacement bucket is `pending` or `failed`, this is the previous bucket. `null` when the region applies no bucket.

            - `bucket_name: string`

              The bucket's Cloud Storage name.

            - `project_number: string`

              The number of the Google Cloud project that holds the bucket, in decimal.

        - `BetaGoogleManagedStorageRegionPending object`

          The region is verifying the configured bucket.

          - `type: "pending"`

          - `effective_bucket: BetaGoogleManagedBucketReference or null`

            The bucket that the region applies now. While a replacement bucket is `pending` or `failed`, this is the previous bucket. `null` when the region applies no bucket.

          - `failed_checks: array of BetaGoogleManagedStorageFailedCheck`

            The checks that the latest reported verification attempt failed. Empty when none has failed.

            - `check: "label_mismatch" or "location_mismatch" or "encryption" or 8 more`

              Which check failed, such as `label_mismatch` or `grant_mismatch`. Anthropic may add values.

              - `"label_mismatch"`

              - `"location_mismatch"`

              - `"encryption"`

              - `"versioning"`

              - `"bucket_settings"`

              - `"lifecycle_rules"`

              - `"deletion_policy"`

              - `"grant_mismatch"`

              - `"kms_key_refused"`

              - `"probe_failed"`

              - `"project_not_verified"`

            - `message: string`

              What failed and, where the end customer can fix it, what to change.

            - `role: "ingest" or "read" or "maintenance" or 2 more or null`

              On a check about one of the accounts that Anthropic uses to reach the bucket, that account's kind of access, such as `ingest`. `null` on any other check. Anthropic may add values.

              - `"ingest"`

              - `"read"`

              - `"maintenance"`

              - `"media_erasure"`

              - `"verify"`

        - `BetaGoogleManagedStorageRegionActive object`

          The configured bucket passed verification, and the region applies it.

          - `type: "active"`

          - `effective_bucket: BetaGoogleManagedBucketReference or null`

            The bucket that the region applies now. While a replacement bucket is `pending` or `failed`, this is the previous bucket. `null` when the region applies no bucket.

          - `failed_checks: array of BetaGoogleManagedStorageFailedCheck`

            The checks that the latest reported daily verification failed. Empty when it passed.

            - `check: "label_mismatch" or "location_mismatch" or "encryption" or 8 more`

              Which check failed, such as `label_mismatch` or `grant_mismatch`. Anthropic may add values.

            - `message: string`

              What failed and, where the end customer can fix it, what to change.

            - `role: "ingest" or "read" or "maintenance" or 2 more or null`

              On a check about one of the accounts that Anthropic uses to reach the bucket, that account's kind of access, such as `ingest`. `null` on any other check. Anthropic may add values.

          - `validated_at: string`

            When the status last became `active`, in RFC 3339 format.

            format: date-time

        - `BetaGoogleManagedStorageRegionFailed object`

          The region stopped retrying verification before the configured bucket passed. To restart verification, send the region a bucket again. It can be the same bucket.

          - `type: "failed"`

          - `effective_bucket: BetaGoogleManagedBucketReference or null`

            The bucket that the region applies now. While a replacement bucket is `pending` or `failed`, this is the previous bucket. `null` when the region applies no bucket.

          - `failed_checks: array of BetaGoogleManagedStorageFailedCheck`

            The checks that the last reported verification attempt failed.

            - `check: "label_mismatch" or "location_mismatch" or "encryption" or 8 more`

              Which check failed, such as `label_mismatch` or `grant_mismatch`. Anthropic may add values.

            - `message: string`

              What failed and, where the end customer can fix it, what to change.

            - `role: "ingest" or "read" or "maintenance" or 2 more or null`

              On a check about one of the accounts that Anthropic uses to reach the bucket, that account's kind of access, such as `ingest`. `null` on any other check. Anthropic may add values.

        - `BetaGoogleManagedStorageRegionSuspended object`

          Anthropic has withdrawn or paused its approval of customer-owned storage for this profile, so the region does not apply the control.

          - `type: "suspended"`

          - `effective_bucket: BetaGoogleManagedBucketReference or null`

            The bucket that the region applies now. While a replacement bucket is `pending` or `failed`, this is the previous bucket. `null` when the region applies no bucket.

  - `updated_at: string`

    When an update last changed a control, or a region's status last changed, in RFC 3339 format. A region that starts or stops reading `suspended`, a change to `last_checked_at` alone, and the removal of a retired entry do not count.

    format: date-time

  - `user_profile_id: string`

    The ID of the user profile that these controls belong to (`uprof_...`).

### Example

```bash
curl https://api.anthropic.com/v1/user_profiles/$USER_PROFILE_ID/providers/google/data_controls \
    -H 'Content-Type: application/json' \
    -H 'anthropic-version: 2026-10-21' \
    -H 'anthropic-beta: user-profiles-2026-09-04,google-managed-data-controls-2026-09-01' \
    -H "Authorization: Bearer $ANTHROPIC_API_KEY" \
    -d '{
          "cmek": {
            "type": "enabled",
            "external_key_ids": {
              "us": "ekey_01SDCCSbTxrXDpWc1phhtcfK"
            }
          }
        }'
```

#### Response (200)

```json
{
  "bucket_label_value": "2f6d8c3a-91b4-4e57-8a0c-d5e1f7b3a924",
  "cmek": {
    "retired_keys": [
      {
        "expires_at": "2026-09-29T09:14:03Z",
        "external_key_id": "ekey_01SDCCSbTxrXDpWc1phhtcfK",
        "region": "us"
      }
    ],
    "type": "disabled"
  },
  "storage": {
    "retired_buckets": [],
    "type": "disabled"
  },
  "type": "google_managed_data_controls",
  "updated_at": "2026-08-30T09:14:03Z",
  "user_profile_id": "uprof_011CZkZCu8hGbp5mYRQgUmz9"
}
```

## Domain types

### Beta Google Managed Bucket Reference

- `BetaGoogleManagedBucketReference object`

  A Cloud Storage bucket, named by the project that holds it and by its own name.

  - `bucket_name: string`

    The bucket's Cloud Storage name.

  - `project_number: string`

    The number of the Google Cloud project that holds the bucket, in decimal.

### Beta Google Managed CMEK Control

- `BetaGoogleManagedCMEKControl = BetaGoogleManagedCMEKDisabled or BetaGoogleManagedCMEKEnabled`

  The customer-managed encryption key control, discriminated by `type`.

  - `BetaGoogleManagedCMEKDisabled object`

    The control is off and has no keys.

    - `type: "disabled"`

    - `retired_keys: array of BetaGoogleManagedRetiredKey`

      Keys that a region has retired, earliest `expires_at` first.

      - `expires_at: string`

        When this entry is removed, in RFC 3339 format.

        format: date-time

      - `external_key_id: string`

        The ID of the retired External Key (`ekey_...`).

      - `region: string`

        The code of the region that retired the key.

  - `BetaGoogleManagedCMEKEnabled object`

    The control is on and has a key for at least one region.

    - `type: "enabled"`

    - `external_key_ids: map[string]`

      The ID of the External Key configured for each region (`ekey_...`), keyed by region code. A region with no key is left out.

    - `retired_keys: array of BetaGoogleManagedRetiredKey`

      Keys that a region has retired, earliest `expires_at` first.

      - `expires_at: string`

        When this entry is removed, in RFC 3339 format.

        format: date-time

      - `external_key_id: string`

        The ID of the retired External Key (`ekey_...`).

      - `region: string`

        The code of the region that retired the key.

    - `status: map[BetaGoogleManagedCMEKRegionStatus]`

      Each region's status for the control, keyed by region code. A region that your organization is not offered may have no entry, and Anthropic may add regions.

      - `BetaGoogleManagedCMEKRegionNotConfigured object`

        No key is set for this region.

        - `type: "not_configured"`

        - `effective_external_key_id: string or null`

          The ID of the External Key that the region applies now (`ekey_...`). While a replacement key is `pending` or `failed`, this is the previous key. `null` when the region applies no key.

      - `BetaGoogleManagedCMEKRegionPending object`

        The region is validating the configured key, or the key has passed validation and the region has not started to apply it.

        - `type: "pending"`

        - `effective_external_key_id: string or null`

          The ID of the External Key that the region applies now (`ekey_...`). While a replacement key is `pending` or `failed`, this is the previous key. `null` when the region applies no key.

        - `error: string or null`

          Why the latest validation attempt failed. `null` when no attempt has failed.

      - `BetaGoogleManagedCMEKRegionActive object`

        The configured key passed validation, and the region applies it.

        - `type: "active"`

        - `effective_external_key_id: string or null`

          The ID of the External Key that the region applies now (`ekey_...`). While a replacement key is `pending` or `failed`, this is the previous key. `null` when the region applies no key.

        - `error: string or null`

          Why Google Cloud KMS refused the region's latest use of the key. `null` when the region has no refusal to report. A `null` does not mean that the key works.

        - `last_checked_at: string or null`

          When the region last got a successful answer from Google Cloud KMS for the key, in RFC 3339 format. `null` when it has none to report.

          format: date-time

        - `validated_at: string`

          When the status last became `active`, in RFC 3339 format.

          format: date-time

      - `BetaGoogleManagedCMEKRegionFailed object`

        The region stopped retrying validation before the configured key passed. To restart validation, send the region a key again. It can be the same key.

        - `type: "failed"`

        - `effective_external_key_id: string or null`

          The ID of the External Key that the region applies now (`ekey_...`). While a replacement key is `pending` or `failed`, this is the previous key. `null` when the region applies no key.

        - `error: string`

          Why the region cannot use the configured key.

      - `BetaGoogleManagedCMEKRegionSuspended object`

        Anthropic has withdrawn or paused its approval of customer-managed keys for this profile, so the region does not apply the control.

        - `type: "suspended"`

        - `effective_external_key_id: string or null`

          The ID of the External Key that the region applies now (`ekey_...`). While a replacement key is `pending` or `failed`, this is the previous key. `null` when the region applies no key.

### Beta Google Managed CMEK Control Params

- `BetaGoogleManagedCMEKControlParams = BetaGoogleManagedCMEKDisabledParams or BetaGoogleManagedCMEKEnabledParams`

  How to set the `cmek` control, discriminated by `type`.

  - `BetaGoogleManagedCMEKDisabledParams object`

    Turns the control off and removes every region's key.

    - `type: "disabled"`

  - `BetaGoogleManagedCMEKEnabledParams object`

    Turns the control on, or changes its keys while it is on.

    - `type: "enabled"`

    - `external_key_ids: optional map[string] or null`

      The External Key to use in each region, keyed by region code, such as `us` or `eu`. An External Key ID (`ekey_...`) sets that region's key, `null` removes it, and a region you leave out keeps its key. While the control is on, at least one region must have a key.

### Beta Google Managed CMEK Disabled

- `BetaGoogleManagedCMEKDisabled object`

  The control is off and has no keys.

  - `type: "disabled"`

  - `retired_keys: array of BetaGoogleManagedRetiredKey`

    Keys that a region has retired, earliest `expires_at` first.

    - `expires_at: string`

      When this entry is removed, in RFC 3339 format.

      format: date-time

    - `external_key_id: string`

      The ID of the retired External Key (`ekey_...`).

    - `region: string`

      The code of the region that retired the key.

### Beta Google Managed CMEK Disabled Params

- `BetaGoogleManagedCMEKDisabledParams object`

  Turns the control off and removes every region's key.

  - `type: "disabled"`

### Beta Google Managed CMEK Enabled

- `BetaGoogleManagedCMEKEnabled object`

  The control is on and has a key for at least one region.

  - `type: "enabled"`

  - `external_key_ids: map[string]`

    The ID of the External Key configured for each region (`ekey_...`), keyed by region code. A region with no key is left out.

  - `retired_keys: array of BetaGoogleManagedRetiredKey`

    Keys that a region has retired, earliest `expires_at` first.

    - `expires_at: string`

      When this entry is removed, in RFC 3339 format.

      format: date-time

    - `external_key_id: string`

      The ID of the retired External Key (`ekey_...`).

    - `region: string`

      The code of the region that retired the key.

  - `status: map[BetaGoogleManagedCMEKRegionStatus]`

    Each region's status for the control, keyed by region code. A region that your organization is not offered may have no entry, and Anthropic may add regions.

    - `BetaGoogleManagedCMEKRegionNotConfigured object`

      No key is set for this region.

      - `type: "not_configured"`

      - `effective_external_key_id: string or null`

        The ID of the External Key that the region applies now (`ekey_...`). While a replacement key is `pending` or `failed`, this is the previous key. `null` when the region applies no key.

    - `BetaGoogleManagedCMEKRegionPending object`

      The region is validating the configured key, or the key has passed validation and the region has not started to apply it.

      - `type: "pending"`

      - `effective_external_key_id: string or null`

        The ID of the External Key that the region applies now (`ekey_...`). While a replacement key is `pending` or `failed`, this is the previous key. `null` when the region applies no key.

      - `error: string or null`

        Why the latest validation attempt failed. `null` when no attempt has failed.

    - `BetaGoogleManagedCMEKRegionActive object`

      The configured key passed validation, and the region applies it.

      - `type: "active"`

      - `effective_external_key_id: string or null`

        The ID of the External Key that the region applies now (`ekey_...`). While a replacement key is `pending` or `failed`, this is the previous key. `null` when the region applies no key.

      - `error: string or null`

        Why Google Cloud KMS refused the region's latest use of the key. `null` when the region has no refusal to report. A `null` does not mean that the key works.

      - `last_checked_at: string or null`

        When the region last got a successful answer from Google Cloud KMS for the key, in RFC 3339 format. `null` when it has none to report.

        format: date-time

      - `validated_at: string`

        When the status last became `active`, in RFC 3339 format.

        format: date-time

    - `BetaGoogleManagedCMEKRegionFailed object`

      The region stopped retrying validation before the configured key passed. To restart validation, send the region a key again. It can be the same key.

      - `type: "failed"`

      - `effective_external_key_id: string or null`

        The ID of the External Key that the region applies now (`ekey_...`). While a replacement key is `pending` or `failed`, this is the previous key. `null` when the region applies no key.

      - `error: string`

        Why the region cannot use the configured key.

    - `BetaGoogleManagedCMEKRegionSuspended object`

      Anthropic has withdrawn or paused its approval of customer-managed keys for this profile, so the region does not apply the control.

      - `type: "suspended"`

      - `effective_external_key_id: string or null`

        The ID of the External Key that the region applies now (`ekey_...`). While a replacement key is `pending` or `failed`, this is the previous key. `null` when the region applies no key.

### Beta Google Managed CMEK Enabled Params

- `BetaGoogleManagedCMEKEnabledParams object`

  Turns the control on, or changes its keys while it is on.

  - `type: "enabled"`

  - `external_key_ids: optional map[string] or null`

    The External Key to use in each region, keyed by region code, such as `us` or `eu`. An External Key ID (`ekey_...`) sets that region's key, `null` removes it, and a region you leave out keeps its key. While the control is on, at least one region must have a key.

### Beta Google Managed CMEK Region Active

- `BetaGoogleManagedCMEKRegionActive object`

  The configured key passed validation, and the region applies it.

  - `type: "active"`

  - `effective_external_key_id: string or null`

    The ID of the External Key that the region applies now (`ekey_...`). While a replacement key is `pending` or `failed`, this is the previous key. `null` when the region applies no key.

  - `error: string or null`

    Why Google Cloud KMS refused the region's latest use of the key. `null` when the region has no refusal to report. A `null` does not mean that the key works.

  - `last_checked_at: string or null`

    When the region last got a successful answer from Google Cloud KMS for the key, in RFC 3339 format. `null` when it has none to report.

    format: date-time

  - `validated_at: string`

    When the status last became `active`, in RFC 3339 format.

    format: date-time

### Beta Google Managed CMEK Region Failed

- `BetaGoogleManagedCMEKRegionFailed object`

  The region stopped retrying validation before the configured key passed. To restart validation, send the region a key again. It can be the same key.

  - `type: "failed"`

  - `effective_external_key_id: string or null`

    The ID of the External Key that the region applies now (`ekey_...`). While a replacement key is `pending` or `failed`, this is the previous key. `null` when the region applies no key.

  - `error: string`

    Why the region cannot use the configured key.

### Beta Google Managed CMEK Region Not Configured

- `BetaGoogleManagedCMEKRegionNotConfigured object`

  No key is set for this region.

  - `type: "not_configured"`

  - `effective_external_key_id: string or null`

    The ID of the External Key that the region applies now (`ekey_...`). While a replacement key is `pending` or `failed`, this is the previous key. `null` when the region applies no key.

### Beta Google Managed CMEK Region Pending

- `BetaGoogleManagedCMEKRegionPending object`

  The region is validating the configured key, or the key has passed validation and the region has not started to apply it.

  - `type: "pending"`

  - `effective_external_key_id: string or null`

    The ID of the External Key that the region applies now (`ekey_...`). While a replacement key is `pending` or `failed`, this is the previous key. `null` when the region applies no key.

  - `error: string or null`

    Why the latest validation attempt failed. `null` when no attempt has failed.

### Beta Google Managed CMEK Region Status

- `BetaGoogleManagedCMEKRegionStatus = BetaGoogleManagedCMEKRegionNotConfigured or BetaGoogleManagedCMEKRegionPending or BetaGoogleManagedCMEKRegionActive or 2 more`

  One region's status for the `cmek` control, discriminated by `type`.

  - `BetaGoogleManagedCMEKRegionNotConfigured object`

    No key is set for this region.

    - `type: "not_configured"`

    - `effective_external_key_id: string or null`

      The ID of the External Key that the region applies now (`ekey_...`). While a replacement key is `pending` or `failed`, this is the previous key. `null` when the region applies no key.

  - `BetaGoogleManagedCMEKRegionPending object`

    The region is validating the configured key, or the key has passed validation and the region has not started to apply it.

    - `type: "pending"`

    - `effective_external_key_id: string or null`

      The ID of the External Key that the region applies now (`ekey_...`). While a replacement key is `pending` or `failed`, this is the previous key. `null` when the region applies no key.

    - `error: string or null`

      Why the latest validation attempt failed. `null` when no attempt has failed.

  - `BetaGoogleManagedCMEKRegionActive object`

    The configured key passed validation, and the region applies it.

    - `type: "active"`

    - `effective_external_key_id: string or null`

      The ID of the External Key that the region applies now (`ekey_...`). While a replacement key is `pending` or `failed`, this is the previous key. `null` when the region applies no key.

    - `error: string or null`

      Why Google Cloud KMS refused the region's latest use of the key. `null` when the region has no refusal to report. A `null` does not mean that the key works.

    - `last_checked_at: string or null`

      When the region last got a successful answer from Google Cloud KMS for the key, in RFC 3339 format. `null` when it has none to report.

      format: date-time

    - `validated_at: string`

      When the status last became `active`, in RFC 3339 format.

      format: date-time

  - `BetaGoogleManagedCMEKRegionFailed object`

    The region stopped retrying validation before the configured key passed. To restart validation, send the region a key again. It can be the same key.

    - `type: "failed"`

    - `effective_external_key_id: string or null`

      The ID of the External Key that the region applies now (`ekey_...`). While a replacement key is `pending` or `failed`, this is the previous key. `null` when the region applies no key.

    - `error: string`

      Why the region cannot use the configured key.

  - `BetaGoogleManagedCMEKRegionSuspended object`

    Anthropic has withdrawn or paused its approval of customer-managed keys for this profile, so the region does not apply the control.

    - `type: "suspended"`

    - `effective_external_key_id: string or null`

      The ID of the External Key that the region applies now (`ekey_...`). While a replacement key is `pending` or `failed`, this is the previous key. `null` when the region applies no key.

### Beta Google Managed CMEK Region Suspended

- `BetaGoogleManagedCMEKRegionSuspended object`

  Anthropic has withdrawn or paused its approval of customer-managed keys for this profile, so the region does not apply the control.

  - `type: "suspended"`

  - `effective_external_key_id: string or null`

    The ID of the External Key that the region applies now (`ekey_...`). While a replacement key is `pending` or `failed`, this is the previous key. `null` when the region applies no key.

### Beta Google Managed Data Controls

- `BetaGoogleManagedDataControls object`

  A user profile's encryption key and storage bucket settings for Claude on Google Cloud's Agent Platform. Every user profile has one of these objects. You can read and update it, but not create or delete it. Keys and buckets are set for each region. A request's region depends on the Google endpoint it is sent to: `us` is the US multi-region endpoint and the regional endpoint of every location whose name starts with `us-`, `eu` is the EU multi-region endpoint and the regional endpoint of every location whose name starts with `europe-`, `sg` is the `asia-southeast1` regional endpoint, and `global` is the global endpoint, wherever Google serves the request. Anthropic may add regions.

  - `type: "google_managed_data_controls"`

    Object type. Always `google_managed_data_controls`.

  - `bucket_label_value: string`

    The label value that every bucket set up for this profile must have. It never changes.

  - `cmek: BetaGoogleManagedCMEKControl`

    The customer-managed encryption key control: the key in the end customer's Google Cloud KMS that is set for each region.

    - `BetaGoogleManagedCMEKDisabled object`

      The control is off and has no keys.

      - `type: "disabled"`

      - `retired_keys: array of BetaGoogleManagedRetiredKey`

        Keys that a region has retired, earliest `expires_at` first.

        - `expires_at: string`

          When this entry is removed, in RFC 3339 format.

          format: date-time

        - `external_key_id: string`

          The ID of the retired External Key (`ekey_...`).

        - `region: string`

          The code of the region that retired the key.

    - `BetaGoogleManagedCMEKEnabled object`

      The control is on and has a key for at least one region.

      - `type: "enabled"`

      - `external_key_ids: map[string]`

        The ID of the External Key configured for each region (`ekey_...`), keyed by region code. A region with no key is left out.

      - `retired_keys: array of BetaGoogleManagedRetiredKey`

        Keys that a region has retired, earliest `expires_at` first.

        - `expires_at: string`

          When this entry is removed, in RFC 3339 format.

          format: date-time

        - `external_key_id: string`

          The ID of the retired External Key (`ekey_...`).

        - `region: string`

          The code of the region that retired the key.

      - `status: map[BetaGoogleManagedCMEKRegionStatus]`

        Each region's status for the control, keyed by region code. A region that your organization is not offered may have no entry, and Anthropic may add regions.

        - `BetaGoogleManagedCMEKRegionNotConfigured object`

          No key is set for this region.

          - `type: "not_configured"`

          - `effective_external_key_id: string or null`

            The ID of the External Key that the region applies now (`ekey_...`). While a replacement key is `pending` or `failed`, this is the previous key. `null` when the region applies no key.

        - `BetaGoogleManagedCMEKRegionPending object`

          The region is validating the configured key, or the key has passed validation and the region has not started to apply it.

          - `type: "pending"`

          - `effective_external_key_id: string or null`

            The ID of the External Key that the region applies now (`ekey_...`). While a replacement key is `pending` or `failed`, this is the previous key. `null` when the region applies no key.

          - `error: string or null`

            Why the latest validation attempt failed. `null` when no attempt has failed.

        - `BetaGoogleManagedCMEKRegionActive object`

          The configured key passed validation, and the region applies it.

          - `type: "active"`

          - `effective_external_key_id: string or null`

            The ID of the External Key that the region applies now (`ekey_...`). While a replacement key is `pending` or `failed`, this is the previous key. `null` when the region applies no key.

          - `error: string or null`

            Why Google Cloud KMS refused the region's latest use of the key. `null` when the region has no refusal to report. A `null` does not mean that the key works.

          - `last_checked_at: string or null`

            When the region last got a successful answer from Google Cloud KMS for the key, in RFC 3339 format. `null` when it has none to report.

            format: date-time

          - `validated_at: string`

            When the status last became `active`, in RFC 3339 format.

            format: date-time

        - `BetaGoogleManagedCMEKRegionFailed object`

          The region stopped retrying validation before the configured key passed. To restart validation, send the region a key again. It can be the same key.

          - `type: "failed"`

          - `effective_external_key_id: string or null`

            The ID of the External Key that the region applies now (`ekey_...`). While a replacement key is `pending` or `failed`, this is the previous key. `null` when the region applies no key.

          - `error: string`

            Why the region cannot use the configured key.

        - `BetaGoogleManagedCMEKRegionSuspended object`

          Anthropic has withdrawn or paused its approval of customer-managed keys for this profile, so the region does not apply the control.

          - `type: "suspended"`

          - `effective_external_key_id: string or null`

            The ID of the External Key that the region applies now (`ekey_...`). While a replacement key is `pending` or `failed`, this is the previous key. `null` when the region applies no key.

  - `storage: BetaGoogleManagedStorageControl`

    The customer-owned storage control: the end customer's Cloud Storage bucket that is set for each region.

    - `BetaGoogleManagedStorageDisabled object`

      The control is off and has no buckets.

      - `type: "disabled"`

      - `retired_buckets: array of BetaGoogleManagedRetiredBucket`

        Buckets that a region has retired, earliest `expires_at` first.

        - `bucket_name: string`

          The bucket's Cloud Storage name.

        - `expires_at: string`

          When this entry is removed, in RFC 3339 format.

          format: date-time

        - `project_number: string`

          The number of the Google Cloud project that holds the bucket, in decimal.

        - `region: string`

          The code of the region that retired the bucket.

    - `BetaGoogleManagedStorageEnabled object`

      The control is on and has a bucket for at least one region.

      - `type: "enabled"`

      - `buckets: map[BetaGoogleManagedStorageBucket]`

        The bucket configured for each region, keyed by region code. A region with no bucket is left out.

        - `bucket_name: string`

          The bucket's Cloud Storage name.

        - `kms_key_name: string or null`

          The resource name of the Cloud KMS key that the bucket encrypts objects under by default. `null` until the region has confirmed the bucket, and when the bucket has no default key.

        - `location: string or null`

          The bucket's location, as Cloud Storage reports it. `null` until the region has confirmed the bucket.

        - `project_id: string or null`

          The ID of the project that holds the bucket. `null` until the region has confirmed the bucket.

        - `project_number: string`

          The number of the Google Cloud project that holds the bucket, in decimal.

      - `retired_buckets: array of BetaGoogleManagedRetiredBucket`

        Buckets that a region has retired, earliest `expires_at` first.

        - `bucket_name: string`

          The bucket's Cloud Storage name.

        - `expires_at: string`

          When this entry is removed, in RFC 3339 format.

          format: date-time

        - `project_number: string`

          The number of the Google Cloud project that holds the bucket, in decimal.

        - `region: string`

          The code of the region that retired the bucket.

      - `status: map[BetaGoogleManagedStorageRegionStatus]`

        Each region's status for the control, keyed by region code. A region that your organization is not offered may have no entry, and Anthropic may add regions.

        - `BetaGoogleManagedStorageRegionNotConfigured object`

          No bucket is set for this region.

          - `type: "not_configured"`

          - `effective_bucket: BetaGoogleManagedBucketReference or null`

            The bucket that the region applies now. While a replacement bucket is `pending` or `failed`, this is the previous bucket. `null` when the region applies no bucket.

            - `bucket_name: string`

              The bucket's Cloud Storage name.

            - `project_number: string`

              The number of the Google Cloud project that holds the bucket, in decimal.

        - `BetaGoogleManagedStorageRegionPending object`

          The region is verifying the configured bucket.

          - `type: "pending"`

          - `effective_bucket: BetaGoogleManagedBucketReference or null`

            The bucket that the region applies now. While a replacement bucket is `pending` or `failed`, this is the previous bucket. `null` when the region applies no bucket.

          - `failed_checks: array of BetaGoogleManagedStorageFailedCheck`

            The checks that the latest reported verification attempt failed. Empty when none has failed.

            - `check: "label_mismatch" or "location_mismatch" or "encryption" or 8 more`

              Which check failed, such as `label_mismatch` or `grant_mismatch`. Anthropic may add values.

              - `"label_mismatch"`

              - `"location_mismatch"`

              - `"encryption"`

              - `"versioning"`

              - `"bucket_settings"`

              - `"lifecycle_rules"`

              - `"deletion_policy"`

              - `"grant_mismatch"`

              - `"kms_key_refused"`

              - `"probe_failed"`

              - `"project_not_verified"`

            - `message: string`

              What failed and, where the end customer can fix it, what to change.

            - `role: "ingest" or "read" or "maintenance" or 2 more or null`

              On a check about one of the accounts that Anthropic uses to reach the bucket, that account's kind of access, such as `ingest`. `null` on any other check. Anthropic may add values.

              - `"ingest"`

              - `"read"`

              - `"maintenance"`

              - `"media_erasure"`

              - `"verify"`

        - `BetaGoogleManagedStorageRegionActive object`

          The configured bucket passed verification, and the region applies it.

          - `type: "active"`

          - `effective_bucket: BetaGoogleManagedBucketReference or null`

            The bucket that the region applies now. While a replacement bucket is `pending` or `failed`, this is the previous bucket. `null` when the region applies no bucket.

          - `failed_checks: array of BetaGoogleManagedStorageFailedCheck`

            The checks that the latest reported daily verification failed. Empty when it passed.

            - `check: "label_mismatch" or "location_mismatch" or "encryption" or 8 more`

              Which check failed, such as `label_mismatch` or `grant_mismatch`. Anthropic may add values.

            - `message: string`

              What failed and, where the end customer can fix it, what to change.

            - `role: "ingest" or "read" or "maintenance" or 2 more or null`

              On a check about one of the accounts that Anthropic uses to reach the bucket, that account's kind of access, such as `ingest`. `null` on any other check. Anthropic may add values.

          - `validated_at: string`

            When the status last became `active`, in RFC 3339 format.

            format: date-time

        - `BetaGoogleManagedStorageRegionFailed object`

          The region stopped retrying verification before the configured bucket passed. To restart verification, send the region a bucket again. It can be the same bucket.

          - `type: "failed"`

          - `effective_bucket: BetaGoogleManagedBucketReference or null`

            The bucket that the region applies now. While a replacement bucket is `pending` or `failed`, this is the previous bucket. `null` when the region applies no bucket.

          - `failed_checks: array of BetaGoogleManagedStorageFailedCheck`

            The checks that the last reported verification attempt failed.

            - `check: "label_mismatch" or "location_mismatch" or "encryption" or 8 more`

              Which check failed, such as `label_mismatch` or `grant_mismatch`. Anthropic may add values.

            - `message: string`

              What failed and, where the end customer can fix it, what to change.

            - `role: "ingest" or "read" or "maintenance" or 2 more or null`

              On a check about one of the accounts that Anthropic uses to reach the bucket, that account's kind of access, such as `ingest`. `null` on any other check. Anthropic may add values.

        - `BetaGoogleManagedStorageRegionSuspended object`

          Anthropic has withdrawn or paused its approval of customer-owned storage for this profile, so the region does not apply the control.

          - `type: "suspended"`

          - `effective_bucket: BetaGoogleManagedBucketReference or null`

            The bucket that the region applies now. While a replacement bucket is `pending` or `failed`, this is the previous bucket. `null` when the region applies no bucket.

  - `updated_at: string`

    When an update last changed a control, or a region's status last changed, in RFC 3339 format. A region that starts or stops reading `suspended`, a change to `last_checked_at` alone, and the removal of a retired entry do not count.

    format: date-time

  - `user_profile_id: string`

    The ID of the user profile that these controls belong to (`uprof_...`).

### Beta Google Managed Retired Bucket

- `BetaGoogleManagedRetiredBucket object`

  A bucket that a region has retired. Until `expires_at`, keep the bucket and Anthropic's access to it as they were when the bucket passed verification.

  - `bucket_name: string`

    The bucket's Cloud Storage name.

  - `expires_at: string`

    When this entry is removed, in RFC 3339 format.

    format: date-time

  - `project_number: string`

    The number of the Google Cloud project that holds the bucket, in decimal.

  - `region: string`

    The code of the region that retired the bucket.

### Beta Google Managed Retired Key

- `BetaGoogleManagedRetiredKey object`

  A key that a region has retired. Keep the key usable until `expires_at`.

  - `expires_at: string`

    When this entry is removed, in RFC 3339 format.

    format: date-time

  - `external_key_id: string`

    The ID of the retired External Key (`ekey_...`).

  - `region: string`

    The code of the region that retired the key.

### Beta Google Managed Storage Bucket

- `BetaGoogleManagedStorageBucket object`

  The bucket configured for a region.

  - `bucket_name: string`

    The bucket's Cloud Storage name.

  - `kms_key_name: string or null`

    The resource name of the Cloud KMS key that the bucket encrypts objects under by default. `null` until the region has confirmed the bucket, and when the bucket has no default key.

  - `location: string or null`

    The bucket's location, as Cloud Storage reports it. `null` until the region has confirmed the bucket.

  - `project_id: string or null`

    The ID of the project that holds the bucket. `null` until the region has confirmed the bucket.

  - `project_number: string`

    The number of the Google Cloud project that holds the bucket, in decimal.

### Beta Google Managed Storage Control

- `BetaGoogleManagedStorageControl = BetaGoogleManagedStorageDisabled or BetaGoogleManagedStorageEnabled`

  The customer-owned storage control, discriminated by `type`.

  - `BetaGoogleManagedStorageDisabled object`

    The control is off and has no buckets.

    - `type: "disabled"`

    - `retired_buckets: array of BetaGoogleManagedRetiredBucket`

      Buckets that a region has retired, earliest `expires_at` first.

      - `bucket_name: string`

        The bucket's Cloud Storage name.

      - `expires_at: string`

        When this entry is removed, in RFC 3339 format.

        format: date-time

      - `project_number: string`

        The number of the Google Cloud project that holds the bucket, in decimal.

      - `region: string`

        The code of the region that retired the bucket.

  - `BetaGoogleManagedStorageEnabled object`

    The control is on and has a bucket for at least one region.

    - `type: "enabled"`

    - `buckets: map[BetaGoogleManagedStorageBucket]`

      The bucket configured for each region, keyed by region code. A region with no bucket is left out.

      - `bucket_name: string`

        The bucket's Cloud Storage name.

      - `kms_key_name: string or null`

        The resource name of the Cloud KMS key that the bucket encrypts objects under by default. `null` until the region has confirmed the bucket, and when the bucket has no default key.

      - `location: string or null`

        The bucket's location, as Cloud Storage reports it. `null` until the region has confirmed the bucket.

      - `project_id: string or null`

        The ID of the project that holds the bucket. `null` until the region has confirmed the bucket.

      - `project_number: string`

        The number of the Google Cloud project that holds the bucket, in decimal.

    - `retired_buckets: array of BetaGoogleManagedRetiredBucket`

      Buckets that a region has retired, earliest `expires_at` first.

      - `bucket_name: string`

        The bucket's Cloud Storage name.

      - `expires_at: string`

        When this entry is removed, in RFC 3339 format.

        format: date-time

      - `project_number: string`

        The number of the Google Cloud project that holds the bucket, in decimal.

      - `region: string`

        The code of the region that retired the bucket.

    - `status: map[BetaGoogleManagedStorageRegionStatus]`

      Each region's status for the control, keyed by region code. A region that your organization is not offered may have no entry, and Anthropic may add regions.

      - `BetaGoogleManagedStorageRegionNotConfigured object`

        No bucket is set for this region.

        - `type: "not_configured"`

        - `effective_bucket: BetaGoogleManagedBucketReference or null`

          The bucket that the region applies now. While a replacement bucket is `pending` or `failed`, this is the previous bucket. `null` when the region applies no bucket.

          - `bucket_name: string`

            The bucket's Cloud Storage name.

          - `project_number: string`

            The number of the Google Cloud project that holds the bucket, in decimal.

      - `BetaGoogleManagedStorageRegionPending object`

        The region is verifying the configured bucket.

        - `type: "pending"`

        - `effective_bucket: BetaGoogleManagedBucketReference or null`

          The bucket that the region applies now. While a replacement bucket is `pending` or `failed`, this is the previous bucket. `null` when the region applies no bucket.

        - `failed_checks: array of BetaGoogleManagedStorageFailedCheck`

          The checks that the latest reported verification attempt failed. Empty when none has failed.

          - `check: "label_mismatch" or "location_mismatch" or "encryption" or 8 more`

            Which check failed, such as `label_mismatch` or `grant_mismatch`. Anthropic may add values.

            - `"label_mismatch"`

            - `"location_mismatch"`

            - `"encryption"`

            - `"versioning"`

            - `"bucket_settings"`

            - `"lifecycle_rules"`

            - `"deletion_policy"`

            - `"grant_mismatch"`

            - `"kms_key_refused"`

            - `"probe_failed"`

            - `"project_not_verified"`

          - `message: string`

            What failed and, where the end customer can fix it, what to change.

          - `role: "ingest" or "read" or "maintenance" or 2 more or null`

            On a check about one of the accounts that Anthropic uses to reach the bucket, that account's kind of access, such as `ingest`. `null` on any other check. Anthropic may add values.

            - `"ingest"`

            - `"read"`

            - `"maintenance"`

            - `"media_erasure"`

            - `"verify"`

      - `BetaGoogleManagedStorageRegionActive object`

        The configured bucket passed verification, and the region applies it.

        - `type: "active"`

        - `effective_bucket: BetaGoogleManagedBucketReference or null`

          The bucket that the region applies now. While a replacement bucket is `pending` or `failed`, this is the previous bucket. `null` when the region applies no bucket.

        - `failed_checks: array of BetaGoogleManagedStorageFailedCheck`

          The checks that the latest reported daily verification failed. Empty when it passed.

          - `check: "label_mismatch" or "location_mismatch" or "encryption" or 8 more`

            Which check failed, such as `label_mismatch` or `grant_mismatch`. Anthropic may add values.

          - `message: string`

            What failed and, where the end customer can fix it, what to change.

          - `role: "ingest" or "read" or "maintenance" or 2 more or null`

            On a check about one of the accounts that Anthropic uses to reach the bucket, that account's kind of access, such as `ingest`. `null` on any other check. Anthropic may add values.

        - `validated_at: string`

          When the status last became `active`, in RFC 3339 format.

          format: date-time

      - `BetaGoogleManagedStorageRegionFailed object`

        The region stopped retrying verification before the configured bucket passed. To restart verification, send the region a bucket again. It can be the same bucket.

        - `type: "failed"`

        - `effective_bucket: BetaGoogleManagedBucketReference or null`

          The bucket that the region applies now. While a replacement bucket is `pending` or `failed`, this is the previous bucket. `null` when the region applies no bucket.

        - `failed_checks: array of BetaGoogleManagedStorageFailedCheck`

          The checks that the last reported verification attempt failed.

          - `check: "label_mismatch" or "location_mismatch" or "encryption" or 8 more`

            Which check failed, such as `label_mismatch` or `grant_mismatch`. Anthropic may add values.

          - `message: string`

            What failed and, where the end customer can fix it, what to change.

          - `role: "ingest" or "read" or "maintenance" or 2 more or null`

            On a check about one of the accounts that Anthropic uses to reach the bucket, that account's kind of access, such as `ingest`. `null` on any other check. Anthropic may add values.

      - `BetaGoogleManagedStorageRegionSuspended object`

        Anthropic has withdrawn or paused its approval of customer-owned storage for this profile, so the region does not apply the control.

        - `type: "suspended"`

        - `effective_bucket: BetaGoogleManagedBucketReference or null`

          The bucket that the region applies now. While a replacement bucket is `pending` or `failed`, this is the previous bucket. `null` when the region applies no bucket.

### Beta Google Managed Storage Control Params

- `BetaGoogleManagedStorageControlParams = BetaGoogleManagedStorageDisabledParams or BetaGoogleManagedStorageEnabledParams`

  How to set the `storage` control, discriminated by `type`.

  - `BetaGoogleManagedStorageDisabledParams object`

    Turns the control off and removes every region's bucket.

    - `type: "disabled"`

  - `BetaGoogleManagedStorageEnabledParams object`

    Turns the control on, or changes its buckets while it is on.

    - `type: "enabled"`

    - `buckets: optional map[BetaGoogleManagedBucketReference]`

      The bucket to use in each region, keyed by region code, such as `us` or `eu`. An object with `project_number` and `bucket_name` sets that region's bucket, `null` removes it, and a region you leave out keeps its bucket. A bucket can serve only one region. While the control is on, at least one region must have a bucket.

      - `bucket_name: string`

        The bucket's Cloud Storage name.

      - `project_number: string`

        The number of the Google Cloud project that holds the bucket, in decimal.

### Beta Google Managed Storage Disabled

- `BetaGoogleManagedStorageDisabled object`

  The control is off and has no buckets.

  - `type: "disabled"`

  - `retired_buckets: array of BetaGoogleManagedRetiredBucket`

    Buckets that a region has retired, earliest `expires_at` first.

    - `bucket_name: string`

      The bucket's Cloud Storage name.

    - `expires_at: string`

      When this entry is removed, in RFC 3339 format.

      format: date-time

    - `project_number: string`

      The number of the Google Cloud project that holds the bucket, in decimal.

    - `region: string`

      The code of the region that retired the bucket.

### Beta Google Managed Storage Disabled Params

- `BetaGoogleManagedStorageDisabledParams object`

  Turns the control off and removes every region's bucket.

  - `type: "disabled"`

### Beta Google Managed Storage Enabled

- `BetaGoogleManagedStorageEnabled object`

  The control is on and has a bucket for at least one region.

  - `type: "enabled"`

  - `buckets: map[BetaGoogleManagedStorageBucket]`

    The bucket configured for each region, keyed by region code. A region with no bucket is left out.

    - `bucket_name: string`

      The bucket's Cloud Storage name.

    - `kms_key_name: string or null`

      The resource name of the Cloud KMS key that the bucket encrypts objects under by default. `null` until the region has confirmed the bucket, and when the bucket has no default key.

    - `location: string or null`

      The bucket's location, as Cloud Storage reports it. `null` until the region has confirmed the bucket.

    - `project_id: string or null`

      The ID of the project that holds the bucket. `null` until the region has confirmed the bucket.

    - `project_number: string`

      The number of the Google Cloud project that holds the bucket, in decimal.

  - `retired_buckets: array of BetaGoogleManagedRetiredBucket`

    Buckets that a region has retired, earliest `expires_at` first.

    - `bucket_name: string`

      The bucket's Cloud Storage name.

    - `expires_at: string`

      When this entry is removed, in RFC 3339 format.

      format: date-time

    - `project_number: string`

      The number of the Google Cloud project that holds the bucket, in decimal.

    - `region: string`

      The code of the region that retired the bucket.

  - `status: map[BetaGoogleManagedStorageRegionStatus]`

    Each region's status for the control, keyed by region code. A region that your organization is not offered may have no entry, and Anthropic may add regions.

    - `BetaGoogleManagedStorageRegionNotConfigured object`

      No bucket is set for this region.

      - `type: "not_configured"`

      - `effective_bucket: BetaGoogleManagedBucketReference or null`

        The bucket that the region applies now. While a replacement bucket is `pending` or `failed`, this is the previous bucket. `null` when the region applies no bucket.

        - `bucket_name: string`

          The bucket's Cloud Storage name.

        - `project_number: string`

          The number of the Google Cloud project that holds the bucket, in decimal.

    - `BetaGoogleManagedStorageRegionPending object`

      The region is verifying the configured bucket.

      - `type: "pending"`

      - `effective_bucket: BetaGoogleManagedBucketReference or null`

        The bucket that the region applies now. While a replacement bucket is `pending` or `failed`, this is the previous bucket. `null` when the region applies no bucket.

      - `failed_checks: array of BetaGoogleManagedStorageFailedCheck`

        The checks that the latest reported verification attempt failed. Empty when none has failed.

        - `check: "label_mismatch" or "location_mismatch" or "encryption" or 8 more`

          Which check failed, such as `label_mismatch` or `grant_mismatch`. Anthropic may add values.

          - `"label_mismatch"`

          - `"location_mismatch"`

          - `"encryption"`

          - `"versioning"`

          - `"bucket_settings"`

          - `"lifecycle_rules"`

          - `"deletion_policy"`

          - `"grant_mismatch"`

          - `"kms_key_refused"`

          - `"probe_failed"`

          - `"project_not_verified"`

        - `message: string`

          What failed and, where the end customer can fix it, what to change.

        - `role: "ingest" or "read" or "maintenance" or 2 more or null`

          On a check about one of the accounts that Anthropic uses to reach the bucket, that account's kind of access, such as `ingest`. `null` on any other check. Anthropic may add values.

          - `"ingest"`

          - `"read"`

          - `"maintenance"`

          - `"media_erasure"`

          - `"verify"`

    - `BetaGoogleManagedStorageRegionActive object`

      The configured bucket passed verification, and the region applies it.

      - `type: "active"`

      - `effective_bucket: BetaGoogleManagedBucketReference or null`

        The bucket that the region applies now. While a replacement bucket is `pending` or `failed`, this is the previous bucket. `null` when the region applies no bucket.

      - `failed_checks: array of BetaGoogleManagedStorageFailedCheck`

        The checks that the latest reported daily verification failed. Empty when it passed.

        - `check: "label_mismatch" or "location_mismatch" or "encryption" or 8 more`

          Which check failed, such as `label_mismatch` or `grant_mismatch`. Anthropic may add values.

        - `message: string`

          What failed and, where the end customer can fix it, what to change.

        - `role: "ingest" or "read" or "maintenance" or 2 more or null`

          On a check about one of the accounts that Anthropic uses to reach the bucket, that account's kind of access, such as `ingest`. `null` on any other check. Anthropic may add values.

      - `validated_at: string`

        When the status last became `active`, in RFC 3339 format.

        format: date-time

    - `BetaGoogleManagedStorageRegionFailed object`

      The region stopped retrying verification before the configured bucket passed. To restart verification, send the region a bucket again. It can be the same bucket.

      - `type: "failed"`

      - `effective_bucket: BetaGoogleManagedBucketReference or null`

        The bucket that the region applies now. While a replacement bucket is `pending` or `failed`, this is the previous bucket. `null` when the region applies no bucket.

      - `failed_checks: array of BetaGoogleManagedStorageFailedCheck`

        The checks that the last reported verification attempt failed.

        - `check: "label_mismatch" or "location_mismatch" or "encryption" or 8 more`

          Which check failed, such as `label_mismatch` or `grant_mismatch`. Anthropic may add values.

        - `message: string`

          What failed and, where the end customer can fix it, what to change.

        - `role: "ingest" or "read" or "maintenance" or 2 more or null`

          On a check about one of the accounts that Anthropic uses to reach the bucket, that account's kind of access, such as `ingest`. `null` on any other check. Anthropic may add values.

    - `BetaGoogleManagedStorageRegionSuspended object`

      Anthropic has withdrawn or paused its approval of customer-owned storage for this profile, so the region does not apply the control.

      - `type: "suspended"`

      - `effective_bucket: BetaGoogleManagedBucketReference or null`

        The bucket that the region applies now. While a replacement bucket is `pending` or `failed`, this is the previous bucket. `null` when the region applies no bucket.

### Beta Google Managed Storage Enabled Params

- `BetaGoogleManagedStorageEnabledParams object`

  Turns the control on, or changes its buckets while it is on.

  - `type: "enabled"`

  - `buckets: optional map[BetaGoogleManagedBucketReference]`

    The bucket to use in each region, keyed by region code, such as `us` or `eu`. An object with `project_number` and `bucket_name` sets that region's bucket, `null` removes it, and a region you leave out keeps its bucket. A bucket can serve only one region. While the control is on, at least one region must have a bucket.

    - `bucket_name: string`

      The bucket's Cloud Storage name.

    - `project_number: string`

      The number of the Google Cloud project that holds the bucket, in decimal.

### Beta Google Managed Storage Failed Check

- `BetaGoogleManagedStorageFailedCheck object`

  One check that a verification attempt failed.

  - `check: "label_mismatch" or "location_mismatch" or "encryption" or 8 more`

    Which check failed, such as `label_mismatch` or `grant_mismatch`. Anthropic may add values.

    - `"label_mismatch"`

    - `"location_mismatch"`

    - `"encryption"`

    - `"versioning"`

    - `"bucket_settings"`

    - `"lifecycle_rules"`

    - `"deletion_policy"`

    - `"grant_mismatch"`

    - `"kms_key_refused"`

    - `"probe_failed"`

    - `"project_not_verified"`

  - `message: string`

    What failed and, where the end customer can fix it, what to change.

  - `role: "ingest" or "read" or "maintenance" or 2 more or null`

    On a check about one of the accounts that Anthropic uses to reach the bucket, that account's kind of access, such as `ingest`. `null` on any other check. Anthropic may add values.

    - `"ingest"`

    - `"read"`

    - `"maintenance"`

    - `"media_erasure"`

    - `"verify"`

### Beta Google Managed Storage Region Active

- `BetaGoogleManagedStorageRegionActive object`

  The configured bucket passed verification, and the region applies it.

  - `type: "active"`

  - `effective_bucket: BetaGoogleManagedBucketReference or null`

    The bucket that the region applies now. While a replacement bucket is `pending` or `failed`, this is the previous bucket. `null` when the region applies no bucket.

    - `bucket_name: string`

      The bucket's Cloud Storage name.

    - `project_number: string`

      The number of the Google Cloud project that holds the bucket, in decimal.

  - `failed_checks: array of BetaGoogleManagedStorageFailedCheck`

    The checks that the latest reported daily verification failed. Empty when it passed.

    - `check: "label_mismatch" or "location_mismatch" or "encryption" or 8 more`

      Which check failed, such as `label_mismatch` or `grant_mismatch`. Anthropic may add values.

      - `"label_mismatch"`

      - `"location_mismatch"`

      - `"encryption"`

      - `"versioning"`

      - `"bucket_settings"`

      - `"lifecycle_rules"`

      - `"deletion_policy"`

      - `"grant_mismatch"`

      - `"kms_key_refused"`

      - `"probe_failed"`

      - `"project_not_verified"`

    - `message: string`

      What failed and, where the end customer can fix it, what to change.

    - `role: "ingest" or "read" or "maintenance" or 2 more or null`

      On a check about one of the accounts that Anthropic uses to reach the bucket, that account's kind of access, such as `ingest`. `null` on any other check. Anthropic may add values.

      - `"ingest"`

      - `"read"`

      - `"maintenance"`

      - `"media_erasure"`

      - `"verify"`

  - `validated_at: string`

    When the status last became `active`, in RFC 3339 format.

    format: date-time

### Beta Google Managed Storage Region Failed

- `BetaGoogleManagedStorageRegionFailed object`

  The region stopped retrying verification before the configured bucket passed. To restart verification, send the region a bucket again. It can be the same bucket.

  - `type: "failed"`

  - `effective_bucket: BetaGoogleManagedBucketReference or null`

    The bucket that the region applies now. While a replacement bucket is `pending` or `failed`, this is the previous bucket. `null` when the region applies no bucket.

    - `bucket_name: string`

      The bucket's Cloud Storage name.

    - `project_number: string`

      The number of the Google Cloud project that holds the bucket, in decimal.

  - `failed_checks: array of BetaGoogleManagedStorageFailedCheck`

    The checks that the last reported verification attempt failed.

    - `check: "label_mismatch" or "location_mismatch" or "encryption" or 8 more`

      Which check failed, such as `label_mismatch` or `grant_mismatch`. Anthropic may add values.

      - `"label_mismatch"`

      - `"location_mismatch"`

      - `"encryption"`

      - `"versioning"`

      - `"bucket_settings"`

      - `"lifecycle_rules"`

      - `"deletion_policy"`

      - `"grant_mismatch"`

      - `"kms_key_refused"`

      - `"probe_failed"`

      - `"project_not_verified"`

    - `message: string`

      What failed and, where the end customer can fix it, what to change.

    - `role: "ingest" or "read" or "maintenance" or 2 more or null`

      On a check about one of the accounts that Anthropic uses to reach the bucket, that account's kind of access, such as `ingest`. `null` on any other check. Anthropic may add values.

      - `"ingest"`

      - `"read"`

      - `"maintenance"`

      - `"media_erasure"`

      - `"verify"`

### Beta Google Managed Storage Region Not Configured

- `BetaGoogleManagedStorageRegionNotConfigured object`

  No bucket is set for this region.

  - `type: "not_configured"`

  - `effective_bucket: BetaGoogleManagedBucketReference or null`

    The bucket that the region applies now. While a replacement bucket is `pending` or `failed`, this is the previous bucket. `null` when the region applies no bucket.

    - `bucket_name: string`

      The bucket's Cloud Storage name.

    - `project_number: string`

      The number of the Google Cloud project that holds the bucket, in decimal.

### Beta Google Managed Storage Region Pending

- `BetaGoogleManagedStorageRegionPending object`

  The region is verifying the configured bucket.

  - `type: "pending"`

  - `effective_bucket: BetaGoogleManagedBucketReference or null`

    The bucket that the region applies now. While a replacement bucket is `pending` or `failed`, this is the previous bucket. `null` when the region applies no bucket.

    - `bucket_name: string`

      The bucket's Cloud Storage name.

    - `project_number: string`

      The number of the Google Cloud project that holds the bucket, in decimal.

  - `failed_checks: array of BetaGoogleManagedStorageFailedCheck`

    The checks that the latest reported verification attempt failed. Empty when none has failed.

    - `check: "label_mismatch" or "location_mismatch" or "encryption" or 8 more`

      Which check failed, such as `label_mismatch` or `grant_mismatch`. Anthropic may add values.

      - `"label_mismatch"`

      - `"location_mismatch"`

      - `"encryption"`

      - `"versioning"`

      - `"bucket_settings"`

      - `"lifecycle_rules"`

      - `"deletion_policy"`

      - `"grant_mismatch"`

      - `"kms_key_refused"`

      - `"probe_failed"`

      - `"project_not_verified"`

    - `message: string`

      What failed and, where the end customer can fix it, what to change.

    - `role: "ingest" or "read" or "maintenance" or 2 more or null`

      On a check about one of the accounts that Anthropic uses to reach the bucket, that account's kind of access, such as `ingest`. `null` on any other check. Anthropic may add values.

      - `"ingest"`

      - `"read"`

      - `"maintenance"`

      - `"media_erasure"`

      - `"verify"`

### Beta Google Managed Storage Region Status

- `BetaGoogleManagedStorageRegionStatus = BetaGoogleManagedStorageRegionNotConfigured or BetaGoogleManagedStorageRegionPending or BetaGoogleManagedStorageRegionActive or 2 more`

  One region's status for the `storage` control, discriminated by `type`.

  - `BetaGoogleManagedStorageRegionNotConfigured object`

    No bucket is set for this region.

    - `type: "not_configured"`

    - `effective_bucket: BetaGoogleManagedBucketReference or null`

      The bucket that the region applies now. While a replacement bucket is `pending` or `failed`, this is the previous bucket. `null` when the region applies no bucket.

      - `bucket_name: string`

        The bucket's Cloud Storage name.

      - `project_number: string`

        The number of the Google Cloud project that holds the bucket, in decimal.

  - `BetaGoogleManagedStorageRegionPending object`

    The region is verifying the configured bucket.

    - `type: "pending"`

    - `effective_bucket: BetaGoogleManagedBucketReference or null`

      The bucket that the region applies now. While a replacement bucket is `pending` or `failed`, this is the previous bucket. `null` when the region applies no bucket.

    - `failed_checks: array of BetaGoogleManagedStorageFailedCheck`

      The checks that the latest reported verification attempt failed. Empty when none has failed.

      - `check: "label_mismatch" or "location_mismatch" or "encryption" or 8 more`

        Which check failed, such as `label_mismatch` or `grant_mismatch`. Anthropic may add values.

        - `"label_mismatch"`

        - `"location_mismatch"`

        - `"encryption"`

        - `"versioning"`

        - `"bucket_settings"`

        - `"lifecycle_rules"`

        - `"deletion_policy"`

        - `"grant_mismatch"`

        - `"kms_key_refused"`

        - `"probe_failed"`

        - `"project_not_verified"`

      - `message: string`

        What failed and, where the end customer can fix it, what to change.

      - `role: "ingest" or "read" or "maintenance" or 2 more or null`

        On a check about one of the accounts that Anthropic uses to reach the bucket, that account's kind of access, such as `ingest`. `null` on any other check. Anthropic may add values.

        - `"ingest"`

        - `"read"`

        - `"maintenance"`

        - `"media_erasure"`

        - `"verify"`

  - `BetaGoogleManagedStorageRegionActive object`

    The configured bucket passed verification, and the region applies it.

    - `type: "active"`

    - `effective_bucket: BetaGoogleManagedBucketReference or null`

      The bucket that the region applies now. While a replacement bucket is `pending` or `failed`, this is the previous bucket. `null` when the region applies no bucket.

    - `failed_checks: array of BetaGoogleManagedStorageFailedCheck`

      The checks that the latest reported daily verification failed. Empty when it passed.

      - `check: "label_mismatch" or "location_mismatch" or "encryption" or 8 more`

        Which check failed, such as `label_mismatch` or `grant_mismatch`. Anthropic may add values.

      - `message: string`

        What failed and, where the end customer can fix it, what to change.

      - `role: "ingest" or "read" or "maintenance" or 2 more or null`

        On a check about one of the accounts that Anthropic uses to reach the bucket, that account's kind of access, such as `ingest`. `null` on any other check. Anthropic may add values.

    - `validated_at: string`

      When the status last became `active`, in RFC 3339 format.

      format: date-time

  - `BetaGoogleManagedStorageRegionFailed object`

    The region stopped retrying verification before the configured bucket passed. To restart verification, send the region a bucket again. It can be the same bucket.

    - `type: "failed"`

    - `effective_bucket: BetaGoogleManagedBucketReference or null`

      The bucket that the region applies now. While a replacement bucket is `pending` or `failed`, this is the previous bucket. `null` when the region applies no bucket.

    - `failed_checks: array of BetaGoogleManagedStorageFailedCheck`

      The checks that the last reported verification attempt failed.

      - `check: "label_mismatch" or "location_mismatch" or "encryption" or 8 more`

        Which check failed, such as `label_mismatch` or `grant_mismatch`. Anthropic may add values.

      - `message: string`

        What failed and, where the end customer can fix it, what to change.

      - `role: "ingest" or "read" or "maintenance" or 2 more or null`

        On a check about one of the accounts that Anthropic uses to reach the bucket, that account's kind of access, such as `ingest`. `null` on any other check. Anthropic may add values.

  - `BetaGoogleManagedStorageRegionSuspended object`

    Anthropic has withdrawn or paused its approval of customer-owned storage for this profile, so the region does not apply the control.

    - `type: "suspended"`

    - `effective_bucket: BetaGoogleManagedBucketReference or null`

      The bucket that the region applies now. While a replacement bucket is `pending` or `failed`, this is the previous bucket. `null` when the region applies no bucket.

### Beta Google Managed Storage Region Suspended

- `BetaGoogleManagedStorageRegionSuspended object`

  Anthropic has withdrawn or paused its approval of customer-owned storage for this profile, so the region does not apply the control.

  - `type: "suspended"`

  - `effective_bucket: BetaGoogleManagedBucketReference or null`

    The bucket that the region applies now. While a replacement bucket is `pending` or `failed`, this is the previous bucket. `null` when the region applies no bucket.

    - `bucket_name: string`

      The bucket's Cloud Storage name.

    - `project_number: string`

      The number of the Google Cloud project that holds the bucket, in decimal.