---
title: Data Controls
url: https://platform.claude.com/docs/en/api/beta/organization/providers/google/projects/data_controls
---

# Data Controls

## Get Google-Managed Project Data Controls

**GET** `/v1/organizations/providers/google/projects/{project_number}/data_controls`

Get a Google Cloud project's encryption keys and storage buckets for Claude on Google Cloud's Agent Platform, with each region's status.

Your organization must have proved that it owns the project.

### Path parameters

- `project_number: string`

  The Google Cloud project's number, such as `123456789012`, not its project ID.

### Headers

- `"anthropic-version": optional string`

  The version of the Claude API you want to use.

  Read more about versioning and our version history [here](https://platform.claude.com/docs/en/api/versioning?sdk=http).

- `"anthropic-beta": array of AnthropicBeta`

  This endpoint is in beta: requests must send `google-managed-data-controls-2026-09-01` in this header.

  - `string`

  - `"computer-use-2024-10-22"`

  - `"computer-use-2025-01-24"`

  - `"output-128k-2025-02-19"`

  - `"mcp-client-2025-04-04"`

  - `"mcp-client-2025-11-20"`

  - `"dev-full-thinking-2025-05-14"`

  - `"interleaved-thinking-2025-05-14"`

  - `"code-execution-2025-05-22"`

  - `"context-1m-2025-08-07"`

  - `"context-management-2025-06-27"`

  - `"model-context-window-exceeded-2025-08-26"`

  - `"fast-mode-2026-02-01"`

  - `"output-300k-2026-03-24"`

  - `"user-profiles-2026-03-24"`

  - `"user-profiles-2026-08-18"`

  - `"user-profiles-2026-09-04"`

  - `"advisor-tool-2026-03-01"`

  - `"managed-agents-2026-04-01"`

  - `"dreaming-2026-04-21"`

  - `"thinking-token-count-2026-05-13"`

  - `"server-side-fallback-2026-06-01"`

  - `"server-side-fallback-2026-07-01"`

  - `"fallback-credit-2026-06-01"`

  - `"fallback-credit-2026-07-01"`

  - `"agent-memory-2026-07-22"`

  - `"mid-conversation-tool-changes-2026-07-01"`

  - `"compact-2026-01-12"`

  - `"computer-use-2025-11-24"`

  - `"mcp-tunnels-2026-06-22"`

  - `"structured-outputs-2025-11-13"`

  - `"task-budgets-2026-03-13"`

  - `"thinking-display-updates-2026-08-18"`

  - `"mid-conversation-output-config-2026-07-01"`

  - `"thinking-binding-controls-2026-08-01"`

  - `"mid-conversation-system-clear-at-2026-08-21"`

  - `"compact-2026-09-04"`

  - `"inline-tools-2026-09-15"`

  - `"mcp-client-2026-09-15"`

  - `"ce-plugins-2026-09-01"`

  - `"spend-limit-reads-2026-09-26"`

  - `"telemetry-destinations-2026-08-11"`

  - `"webhooks-2026-10-07"`

  - `"admin-user-sign-out-2026-10-08"`

  - `"message-threads-2026-08-12"`

  - `"analytics-usage-cost-2026-08-24"`

  - `"experimental-claude-tag-2026-10-21"`

  - `"admin-ip-allowlist-2026-10-22"`

  - `"ce-claude-code-managed-settings-2026-10-06"`

  - `"ce-connectors-2026-09-16"`

  - `"ce-project-tags-2026-10-09"`

  - `"efs-2026-10-01"`

  - `"google-managed-data-controls-2026-09-01"`

  - `"mcp-client-2026-11-21"`

  - `"platform-efs-attestation-2026-11-05"`

  - `"resumption-2026-10-08"`

  - `"thinking-display-titles-2026-12-01"`

  - `"user-profiles-billing-2026-10-01"`

### Returns

- `BetaGoogleManagedProjectDataControls object`

  A Google Cloud project's encryption key and storage bucket settings for Claude on Google Cloud's Agent Platform. Your organization has one of these objects for each Google Cloud project that it has proved it owns. You can read and update it, but not create or delete it. Keys and buckets are set for each region. A request's region depends on the Google endpoint it is sent to: `us` is the US multi-region endpoint and the regional endpoint of every location whose name starts with `us-`, `eu` is the EU multi-region endpoint and the regional endpoint of every location whose name starts with `europe-`, `sg` is the `asia-southeast1` regional endpoint, and `global` is the global endpoint, wherever Google serves the request. Anthropic may add regions.

  - `type: "google_managed_project_data_controls"`

    Object type. Always `google_managed_project_data_controls`.

    default: google_managed_project_data_controls

  - `cmek: BetaGoogleManagedProjectCMEKControl`

    The customer-managed encryption key control: the key in your Google Cloud KMS that is set for each region. It covers the project's requests that name no user profile, or a user profile that has no key of its own for the project.

    - `BetaGoogleManagedProjectCMEKDisabled object`

      The control is off and has no keys.

      - `type: "disabled"`

        default: disabled

      - `retired_keys: array of BetaGoogleManagedProjectRetiredKey`

        Keys that a region has retired, earliest `expires_at` first.

        - `expires_at: string`

          When this entry is removed, in RFC 3339 format.

          format: date-time

        - `external_key_id: string`

          The ID of the retired External Key (`ekey_...`).

        - `region: string`

          The code of the region that retired the key.

    - `BetaGoogleManagedProjectCMEKEnabled object`

      The control is on and has a key for at least one region.

      - `type: "enabled"`

        default: enabled

      - `external_key_ids: map[string]`

        The ID of the External Key configured for each region (`ekey_...`), keyed by region code. A region with no key is left out.

      - `retired_keys: array of BetaGoogleManagedProjectRetiredKey`

        Keys that a region has retired, earliest `expires_at` first.

        - `expires_at: string`

          When this entry is removed, in RFC 3339 format.

          format: date-time

        - `external_key_id: string`

          The ID of the retired External Key (`ekey_...`).

        - `region: string`

          The code of the region that retired the key.

      - `status: map[BetaGoogleManagedProjectCMEKRegionStatus]`

        Each region's status for the control, keyed by region code. A region that your organization is not offered may have no entry, and Anthropic may add regions.

        - `BetaGoogleManagedProjectCMEKRegionNotConfigured object`

          No key is set for this region.

          - `type: "not_configured"`

            default: not_configured

          - `effective_external_key_id: string or null`

            The ID of the External Key that the region applies now (`ekey_...`). While a replacement key is `pending` or `failed`, this is the previous key. `null` when the region applies no key.

        - `BetaGoogleManagedProjectCMEKRegionPending object`

          The region is validating the configured key, or the key has passed validation and the region has not started to apply it.

          - `type: "pending"`

            default: pending

          - `effective_external_key_id: string or null`

            The ID of the External Key that the region applies now (`ekey_...`). While a replacement key is `pending` or `failed`, this is the previous key. `null` when the region applies no key.

          - `error: string or null`

            Why the latest validation attempt failed. `null` when no attempt has failed.

        - `BetaGoogleManagedProjectCMEKRegionActive object`

          The configured key passed validation, and the region applies it.

          - `type: "active"`

            default: active

          - `effective_external_key_id: string or null`

            The ID of the External Key that the region applies now (`ekey_...`). While a replacement key is `pending` or `failed`, this is the previous key. `null` when the region applies no key.

          - `error: string or null`

            Why Google Cloud KMS refused the region's latest use of the key. `null` when the region has no refusal to report. A `null` does not mean that the key works.

          - `last_checked_at: string or null`

            When the region last got a successful answer from Google Cloud KMS for the key, in RFC 3339 format. `null` when it has none to report.

            format: date-time

          - `validated_at: string`

            When the status last became `active`, in RFC 3339 format.

            format: date-time

        - `BetaGoogleManagedProjectCMEKRegionFailed object`

          The region stopped retrying validation before the configured key passed. To restart validation, send the region a key again. It can be the same key.

          - `type: "failed"`

            default: failed

          - `effective_external_key_id: string or null`

            The ID of the External Key that the region applies now (`ekey_...`). While a replacement key is `pending` or `failed`, this is the previous key. `null` when the region applies no key.

          - `error: string`

            Why the region cannot use the configured key.

        - `BetaGoogleManagedProjectCMEKRegionSuspended object`

          Anthropic has withdrawn or paused its approval of customer-managed keys for this project, so the region does not apply the control.

          - `type: "suspended"`

            default: suspended

          - `effective_external_key_id: string or null`

            The ID of the External Key that the region applies now (`ekey_...`). While a replacement key is `pending` or `failed`, this is the previous key. `null` when the region applies no key.

  - `project_number: string`

    The number of the Google Cloud project that these controls belong to, in decimal.

  - `storage: BetaGoogleManagedProjectStorageControl`

    The customer-owned storage control: your Cloud Storage bucket that is set for each region. It covers the project's requests that name no user profile, or a user profile that has no bucket of its own for the project.

    - `BetaGoogleManagedProjectStorageDisabled object`

      The control is off and has no buckets.

      - `type: "disabled"`

        default: disabled

      - `retired_buckets: array of BetaGoogleManagedProjectRetiredBucket`

        Buckets that a region has retired, earliest `expires_at` first.

        - `bucket_name: string`

          The bucket's Cloud Storage name.

        - `expires_at: string`

          When this entry is removed, in RFC 3339 format.

          format: date-time

        - `project_number: string`

          The number of the Google Cloud project that holds the bucket, in decimal.

        - `region: string`

          The code of the region that retired the bucket.

    - `BetaGoogleManagedProjectStorageEnabled object`

      The control is on and has a bucket for at least one region.

      - `type: "enabled"`

        default: enabled

      - `buckets: map[BetaGoogleManagedProjectStorageBucket]`

        The bucket configured for each region, keyed by region code. A region with no bucket is left out.

        - `bucket_name: string`

          The bucket's Cloud Storage name.

        - `kms_key_name: string or null`

          The resource name of the Cloud KMS key that the bucket encrypts objects under by default. `null` until the region has confirmed the bucket, and when the bucket has no default key.

        - `location: string or null`

          The bucket's location, as Cloud Storage reports it. `null` until the region has confirmed the bucket.

        - `project_id: string or null`

          The ID of the project that holds the bucket. `null` until the region has confirmed the bucket.

        - `project_number: string`

          The number of the Google Cloud project that holds the bucket, in decimal.

      - `retired_buckets: array of BetaGoogleManagedProjectRetiredBucket`

        Buckets that a region has retired, earliest `expires_at` first.

        - `bucket_name: string`

          The bucket's Cloud Storage name.

        - `expires_at: string`

          When this entry is removed, in RFC 3339 format.

          format: date-time

        - `project_number: string`

          The number of the Google Cloud project that holds the bucket, in decimal.

        - `region: string`

          The code of the region that retired the bucket.

      - `status: map[BetaGoogleManagedProjectStorageRegionStatus]`

        Each region's status for the control, keyed by region code. A region that your organization is not offered may have no entry, and Anthropic may add regions.

        - `BetaGoogleManagedProjectStorageRegionNotConfigured object`

          No bucket is set for this region.

          - `type: "not_configured"`

            default: not_configured

          - `effective_bucket: BetaGoogleManagedProjectEffectiveBucket or null`

            The bucket that the region applies now. While a replacement bucket is `pending` or `failed`, this is the previous bucket. `null` when the region applies no bucket.

            - `bucket_name: string`

              The bucket's Cloud Storage name.

            - `project_number: string`

              The number of the Google Cloud project that holds the bucket, in decimal.

        - `BetaGoogleManagedProjectStorageRegionPending object`

          The region is verifying the configured bucket.

          - `type: "pending"`

            default: pending

          - `effective_bucket: BetaGoogleManagedProjectEffectiveBucket or null`

            The bucket that the region applies now. While a replacement bucket is `pending` or `failed`, this is the previous bucket. `null` when the region applies no bucket.

          - `failed_checks: array of BetaGoogleManagedProjectStorageFailedCheck`

            The checks that the latest reported verification attempt failed. Empty when none has failed.

            - `check: "bucket_settings" or "deletion_policy" or "encryption" or 8 more`

              Which check failed, such as `label_mismatch` or `grant_mismatch`. Anthropic may add values.

              - `"bucket_settings"`

              - `"deletion_policy"`

              - `"encryption"`

              - `"grant_mismatch"`

              - `"kms_key_refused"`

              - `"label_mismatch"`

              - `"lifecycle_rules"`

              - `"location_mismatch"`

              - `"probe_failed"`

              - `"project_not_verified"`

              - `"versioning"`

            - `message: string`

              What failed and, where you can fix it, what to change.

            - `role: "ingest" or "maintenance" or "media_erasure" or 2 more or null`

              On a check about one of the accounts that Anthropic uses to reach the bucket, that account's kind of access, such as `ingest`. `null` on any other check. Anthropic may add values.

              - `"ingest"`

              - `"maintenance"`

              - `"media_erasure"`

              - `"read"`

              - `"verify"`

        - `BetaGoogleManagedProjectStorageRegionActive object`

          The configured bucket passed verification, and the region applies it.

          - `type: "active"`

            default: active

          - `effective_bucket: BetaGoogleManagedProjectEffectiveBucket or null`

            The bucket that the region applies now. While a replacement bucket is `pending` or `failed`, this is the previous bucket. `null` when the region applies no bucket.

          - `failed_checks: array of BetaGoogleManagedProjectStorageFailedCheck`

            The checks that the latest reported daily verification failed. Empty when it passed.

            - `check: "bucket_settings" or "deletion_policy" or "encryption" or 8 more`

              Which check failed, such as `label_mismatch` or `grant_mismatch`. Anthropic may add values.

            - `message: string`

              What failed and, where you can fix it, what to change.

            - `role: "ingest" or "maintenance" or "media_erasure" or 2 more or null`

              On a check about one of the accounts that Anthropic uses to reach the bucket, that account's kind of access, such as `ingest`. `null` on any other check. Anthropic may add values.

          - `validated_at: string`

            When the status last became `active`, in RFC 3339 format.

            format: date-time

        - `BetaGoogleManagedProjectStorageRegionFailed object`

          The region stopped retrying verification before the configured bucket passed. To restart verification, send the region a bucket again. It can be the same bucket.

          - `type: "failed"`

            default: failed

          - `effective_bucket: BetaGoogleManagedProjectEffectiveBucket or null`

            The bucket that the region applies now. While a replacement bucket is `pending` or `failed`, this is the previous bucket. `null` when the region applies no bucket.

          - `failed_checks: array of BetaGoogleManagedProjectStorageFailedCheck`

            The checks that the last reported verification attempt failed.

            - `check: "bucket_settings" or "deletion_policy" or "encryption" or 8 more`

              Which check failed, such as `label_mismatch` or `grant_mismatch`. Anthropic may add values.

            - `message: string`

              What failed and, where you can fix it, what to change.

            - `role: "ingest" or "maintenance" or "media_erasure" or 2 more or null`

              On a check about one of the accounts that Anthropic uses to reach the bucket, that account's kind of access, such as `ingest`. `null` on any other check. Anthropic may add values.

        - `BetaGoogleManagedProjectStorageRegionSuspended object`

          Anthropic has withdrawn or paused its approval of customer-owned storage for this project, so the region does not apply the control.

          - `type: "suspended"`

            default: suspended

          - `effective_bucket: BetaGoogleManagedProjectEffectiveBucket or null`

            The bucket that the region applies now. While a replacement bucket is `pending` or `failed`, this is the previous bucket. `null` when the region applies no bucket.

  - `updated_at: string`

    When an update last changed a control, or a region's status last changed, in RFC 3339 format. A region that starts or stops reading `suspended`, a change to `last_checked_at` alone, and the removal of a retired entry do not count.

    format: date-time

### Example

```bash
curl https://api.anthropic.com/v1/organizations/providers/google/projects/$PROJECT_NUMBER/data_controls \
    -H 'anthropic-version: 2026-10-21' \
    -H 'anthropic-beta: google-managed-data-controls-2026-09-01' \
    -H "Authorization: Bearer $ANTHROPIC_API_KEY"
```

#### Response (200)

```json
{
  "cmek": {
    "retired_keys": [
      {
        "expires_at": "2019-12-27T18:11:19.117Z",
        "external_key_id": "ekey_01SDCCSbTxrXDpWc1phhtcfK",
        "region": "us"
      }
    ],
    "type": "disabled"
  },
  "project_number": "123456789012",
  "storage": {
    "retired_buckets": [
      {
        "bucket_name": "bucket_name",
        "expires_at": "2019-12-27T18:11:19.117Z",
        "project_number": "project_number",
        "region": "us"
      }
    ],
    "type": "disabled"
  },
  "type": "google_managed_project_data_controls",
  "updated_at": "2019-12-27T18:11:19.117Z"
}
```

## Update Google-Managed Project Data Controls

**POST** `/v1/organizations/providers/google/projects/{project_number}/data_controls`

Turn a control on or off, or change the key or bucket set for a region. Controls and regions that you leave out stay as they are.

Your organization must have proved that it owns the project. Only one organization at a time can have controls turned on for a project.

**Requires a credential that identifies a user or a service account**: an OAuth access token with the `org:admin` scope, or an organization-scoped API key that belongs to a user or service account whose organization role can update these controls. The `admin`, `owner` and `primary_owner` roles can. An Admin API key gets a `403` error.

### Path parameters

- `project_number: string`

  The Google Cloud project's number, such as `123456789012`, not its project ID.

### Headers

- `"anthropic-version": optional string`

  The version of the Claude API you want to use.

  Read more about versioning and our version history [here](https://platform.claude.com/docs/en/api/versioning?sdk=http).

- `"anthropic-beta": array of AnthropicBeta`

  This endpoint is in beta: requests must send `google-managed-data-controls-2026-09-01` in this header.

  - `string`

  - `"computer-use-2024-10-22"`

  - `"computer-use-2025-01-24"`

  - `"output-128k-2025-02-19"`

  - `"mcp-client-2025-04-04"`

  - `"mcp-client-2025-11-20"`

  - `"dev-full-thinking-2025-05-14"`

  - `"interleaved-thinking-2025-05-14"`

  - `"code-execution-2025-05-22"`

  - `"context-1m-2025-08-07"`

  - `"context-management-2025-06-27"`

  - `"model-context-window-exceeded-2025-08-26"`

  - `"fast-mode-2026-02-01"`

  - `"output-300k-2026-03-24"`

  - `"user-profiles-2026-03-24"`

  - `"user-profiles-2026-08-18"`

  - `"user-profiles-2026-09-04"`

  - `"advisor-tool-2026-03-01"`

  - `"managed-agents-2026-04-01"`

  - `"dreaming-2026-04-21"`

  - `"thinking-token-count-2026-05-13"`

  - `"server-side-fallback-2026-06-01"`

  - `"server-side-fallback-2026-07-01"`

  - `"fallback-credit-2026-06-01"`

  - `"fallback-credit-2026-07-01"`

  - `"agent-memory-2026-07-22"`

  - `"mid-conversation-tool-changes-2026-07-01"`

  - `"compact-2026-01-12"`

  - `"computer-use-2025-11-24"`

  - `"mcp-tunnels-2026-06-22"`

  - `"structured-outputs-2025-11-13"`

  - `"task-budgets-2026-03-13"`

  - `"thinking-display-updates-2026-08-18"`

  - `"mid-conversation-output-config-2026-07-01"`

  - `"thinking-binding-controls-2026-08-01"`

  - `"mid-conversation-system-clear-at-2026-08-21"`

  - `"compact-2026-09-04"`

  - `"inline-tools-2026-09-15"`

  - `"mcp-client-2026-09-15"`

  - `"ce-plugins-2026-09-01"`

  - `"spend-limit-reads-2026-09-26"`

  - `"telemetry-destinations-2026-08-11"`

  - `"webhooks-2026-10-07"`

  - `"admin-user-sign-out-2026-10-08"`

  - `"message-threads-2026-08-12"`

  - `"analytics-usage-cost-2026-08-24"`

  - `"experimental-claude-tag-2026-10-21"`

  - `"admin-ip-allowlist-2026-10-22"`

  - `"ce-claude-code-managed-settings-2026-10-06"`

  - `"ce-connectors-2026-09-16"`

  - `"ce-project-tags-2026-10-09"`

  - `"efs-2026-10-01"`

  - `"google-managed-data-controls-2026-09-01"`

  - `"mcp-client-2026-11-21"`

  - `"platform-efs-attestation-2026-11-05"`

  - `"resumption-2026-10-08"`

  - `"thinking-display-titles-2026-12-01"`

  - `"user-profiles-billing-2026-10-01"`

### Body parameters

- `cmek: optional BetaGoogleManagedProjectCMEKControlParams`

  The customer-managed encryption key control. Leave it out to keep the control as it is. Send `cmek`, `storage`, or both.

  - `BetaGoogleManagedProjectCMEKDisabledParams object`

    Turns the control off and removes every region's key.

    - `type: "disabled"`

  - `BetaGoogleManagedProjectCMEKEnabledParams object`

    Turns the control on, or changes its keys while it is on.

    - `type: "enabled"`

    - `external_key_ids: optional map[string]`

      The External Key to use in each region, keyed by region code, such as `us` or `eu`. An External Key ID (`ekey_...`) sets that region's key, `null` removes it, and a region you leave out keeps its key. While the control is on, at least one region must have a key.

- `storage: optional BetaGoogleManagedProjectStorageControlParams`

  The customer-owned storage control. Leave it out to keep the control as it is. Send `cmek`, `storage`, or both.

  - `BetaGoogleManagedProjectStorageDisabledParams object`

    Turns the control off and removes every region's bucket.

    - `type: "disabled"`

  - `BetaGoogleManagedProjectStorageEnabledParams object`

    Turns the control on, or changes its buckets while it is on.

    - `type: "enabled"`

    - `buckets: optional map[BetaGoogleManagedProjectBucketReference]`

      The bucket to use in each region, keyed by region code, such as `us` or `eu`. An object with `project_number` and `bucket_name` sets that region's bucket, `null` removes it, and a region you leave out keeps its bucket. A bucket can serve only one region. While the control is on, at least one region must have a bucket.

      - `bucket_name: string`

        The bucket's Cloud Storage name.

      - `project_number: string`

        The number of the Google Cloud project that holds the bucket, in decimal.

### Returns

- `BetaGoogleManagedProjectDataControls object`

  A Google Cloud project's encryption key and storage bucket settings for Claude on Google Cloud's Agent Platform. Your organization has one of these objects for each Google Cloud project that it has proved it owns. You can read and update it, but not create or delete it. Keys and buckets are set for each region. A request's region depends on the Google endpoint it is sent to: `us` is the US multi-region endpoint and the regional endpoint of every location whose name starts with `us-`, `eu` is the EU multi-region endpoint and the regional endpoint of every location whose name starts with `europe-`, `sg` is the `asia-southeast1` regional endpoint, and `global` is the global endpoint, wherever Google serves the request. Anthropic may add regions.

  - `type: "google_managed_project_data_controls"`

    Object type. Always `google_managed_project_data_controls`.

    default: google_managed_project_data_controls

  - `cmek: BetaGoogleManagedProjectCMEKControl`

    The customer-managed encryption key control: the key in your Google Cloud KMS that is set for each region. It covers the project's requests that name no user profile, or a user profile that has no key of its own for the project.

    - `BetaGoogleManagedProjectCMEKDisabled object`

      The control is off and has no keys.

      - `type: "disabled"`

        default: disabled

      - `retired_keys: array of BetaGoogleManagedProjectRetiredKey`

        Keys that a region has retired, earliest `expires_at` first.

        - `expires_at: string`

          When this entry is removed, in RFC 3339 format.

          format: date-time

        - `external_key_id: string`

          The ID of the retired External Key (`ekey_...`).

        - `region: string`

          The code of the region that retired the key.

    - `BetaGoogleManagedProjectCMEKEnabled object`

      The control is on and has a key for at least one region.

      - `type: "enabled"`

        default: enabled

      - `external_key_ids: map[string]`

        The ID of the External Key configured for each region (`ekey_...`), keyed by region code. A region with no key is left out.

      - `retired_keys: array of BetaGoogleManagedProjectRetiredKey`

        Keys that a region has retired, earliest `expires_at` first.

        - `expires_at: string`

          When this entry is removed, in RFC 3339 format.

          format: date-time

        - `external_key_id: string`

          The ID of the retired External Key (`ekey_...`).

        - `region: string`

          The code of the region that retired the key.

      - `status: map[BetaGoogleManagedProjectCMEKRegionStatus]`

        Each region's status for the control, keyed by region code. A region that your organization is not offered may have no entry, and Anthropic may add regions.

        - `BetaGoogleManagedProjectCMEKRegionNotConfigured object`

          No key is set for this region.

          - `type: "not_configured"`

            default: not_configured

          - `effective_external_key_id: string or null`

            The ID of the External Key that the region applies now (`ekey_...`). While a replacement key is `pending` or `failed`, this is the previous key. `null` when the region applies no key.

        - `BetaGoogleManagedProjectCMEKRegionPending object`

          The region is validating the configured key, or the key has passed validation and the region has not started to apply it.

          - `type: "pending"`

            default: pending

          - `effective_external_key_id: string or null`

            The ID of the External Key that the region applies now (`ekey_...`). While a replacement key is `pending` or `failed`, this is the previous key. `null` when the region applies no key.

          - `error: string or null`

            Why the latest validation attempt failed. `null` when no attempt has failed.

        - `BetaGoogleManagedProjectCMEKRegionActive object`

          The configured key passed validation, and the region applies it.

          - `type: "active"`

            default: active

          - `effective_external_key_id: string or null`

            The ID of the External Key that the region applies now (`ekey_...`). While a replacement key is `pending` or `failed`, this is the previous key. `null` when the region applies no key.

          - `error: string or null`

            Why Google Cloud KMS refused the region's latest use of the key. `null` when the region has no refusal to report. A `null` does not mean that the key works.

          - `last_checked_at: string or null`

            When the region last got a successful answer from Google Cloud KMS for the key, in RFC 3339 format. `null` when it has none to report.

            format: date-time

          - `validated_at: string`

            When the status last became `active`, in RFC 3339 format.

            format: date-time

        - `BetaGoogleManagedProjectCMEKRegionFailed object`

          The region stopped retrying validation before the configured key passed. To restart validation, send the region a key again. It can be the same key.

          - `type: "failed"`

            default: failed

          - `effective_external_key_id: string or null`

            The ID of the External Key that the region applies now (`ekey_...`). While a replacement key is `pending` or `failed`, this is the previous key. `null` when the region applies no key.

          - `error: string`

            Why the region cannot use the configured key.

        - `BetaGoogleManagedProjectCMEKRegionSuspended object`

          Anthropic has withdrawn or paused its approval of customer-managed keys for this project, so the region does not apply the control.

          - `type: "suspended"`

            default: suspended

          - `effective_external_key_id: string or null`

            The ID of the External Key that the region applies now (`ekey_...`). While a replacement key is `pending` or `failed`, this is the previous key. `null` when the region applies no key.

  - `project_number: string`

    The number of the Google Cloud project that these controls belong to, in decimal.

  - `storage: BetaGoogleManagedProjectStorageControl`

    The customer-owned storage control: your Cloud Storage bucket that is set for each region. It covers the project's requests that name no user profile, or a user profile that has no bucket of its own for the project.

    - `BetaGoogleManagedProjectStorageDisabled object`

      The control is off and has no buckets.

      - `type: "disabled"`

        default: disabled

      - `retired_buckets: array of BetaGoogleManagedProjectRetiredBucket`

        Buckets that a region has retired, earliest `expires_at` first.

        - `bucket_name: string`

          The bucket's Cloud Storage name.

        - `expires_at: string`

          When this entry is removed, in RFC 3339 format.

          format: date-time

        - `project_number: string`

          The number of the Google Cloud project that holds the bucket, in decimal.

        - `region: string`

          The code of the region that retired the bucket.

    - `BetaGoogleManagedProjectStorageEnabled object`

      The control is on and has a bucket for at least one region.

      - `type: "enabled"`

        default: enabled

      - `buckets: map[BetaGoogleManagedProjectStorageBucket]`

        The bucket configured for each region, keyed by region code. A region with no bucket is left out.

        - `bucket_name: string`

          The bucket's Cloud Storage name.

        - `kms_key_name: string or null`

          The resource name of the Cloud KMS key that the bucket encrypts objects under by default. `null` until the region has confirmed the bucket, and when the bucket has no default key.

        - `location: string or null`

          The bucket's location, as Cloud Storage reports it. `null` until the region has confirmed the bucket.

        - `project_id: string or null`

          The ID of the project that holds the bucket. `null` until the region has confirmed the bucket.

        - `project_number: string`

          The number of the Google Cloud project that holds the bucket, in decimal.

      - `retired_buckets: array of BetaGoogleManagedProjectRetiredBucket`

        Buckets that a region has retired, earliest `expires_at` first.

        - `bucket_name: string`

          The bucket's Cloud Storage name.

        - `expires_at: string`

          When this entry is removed, in RFC 3339 format.

          format: date-time

        - `project_number: string`

          The number of the Google Cloud project that holds the bucket, in decimal.

        - `region: string`

          The code of the region that retired the bucket.

      - `status: map[BetaGoogleManagedProjectStorageRegionStatus]`

        Each region's status for the control, keyed by region code. A region that your organization is not offered may have no entry, and Anthropic may add regions.

        - `BetaGoogleManagedProjectStorageRegionNotConfigured object`

          No bucket is set for this region.

          - `type: "not_configured"`

            default: not_configured

          - `effective_bucket: BetaGoogleManagedProjectEffectiveBucket or null`

            The bucket that the region applies now. While a replacement bucket is `pending` or `failed`, this is the previous bucket. `null` when the region applies no bucket.

            - `bucket_name: string`

              The bucket's Cloud Storage name.

            - `project_number: string`

              The number of the Google Cloud project that holds the bucket, in decimal.

        - `BetaGoogleManagedProjectStorageRegionPending object`

          The region is verifying the configured bucket.

          - `type: "pending"`

            default: pending

          - `effective_bucket: BetaGoogleManagedProjectEffectiveBucket or null`

            The bucket that the region applies now. While a replacement bucket is `pending` or `failed`, this is the previous bucket. `null` when the region applies no bucket.

          - `failed_checks: array of BetaGoogleManagedProjectStorageFailedCheck`

            The checks that the latest reported verification attempt failed. Empty when none has failed.

            - `check: "bucket_settings" or "deletion_policy" or "encryption" or 8 more`

              Which check failed, such as `label_mismatch` or `grant_mismatch`. Anthropic may add values.

              - `"bucket_settings"`

              - `"deletion_policy"`

              - `"encryption"`

              - `"grant_mismatch"`

              - `"kms_key_refused"`

              - `"label_mismatch"`

              - `"lifecycle_rules"`

              - `"location_mismatch"`

              - `"probe_failed"`

              - `"project_not_verified"`

              - `"versioning"`

            - `message: string`

              What failed and, where you can fix it, what to change.

            - `role: "ingest" or "maintenance" or "media_erasure" or 2 more or null`

              On a check about one of the accounts that Anthropic uses to reach the bucket, that account's kind of access, such as `ingest`. `null` on any other check. Anthropic may add values.

              - `"ingest"`

              - `"maintenance"`

              - `"media_erasure"`

              - `"read"`

              - `"verify"`

        - `BetaGoogleManagedProjectStorageRegionActive object`

          The configured bucket passed verification, and the region applies it.

          - `type: "active"`

            default: active

          - `effective_bucket: BetaGoogleManagedProjectEffectiveBucket or null`

            The bucket that the region applies now. While a replacement bucket is `pending` or `failed`, this is the previous bucket. `null` when the region applies no bucket.

          - `failed_checks: array of BetaGoogleManagedProjectStorageFailedCheck`

            The checks that the latest reported daily verification failed. Empty when it passed.

            - `check: "bucket_settings" or "deletion_policy" or "encryption" or 8 more`

              Which check failed, such as `label_mismatch` or `grant_mismatch`. Anthropic may add values.

            - `message: string`

              What failed and, where you can fix it, what to change.

            - `role: "ingest" or "maintenance" or "media_erasure" or 2 more or null`

              On a check about one of the accounts that Anthropic uses to reach the bucket, that account's kind of access, such as `ingest`. `null` on any other check. Anthropic may add values.

          - `validated_at: string`

            When the status last became `active`, in RFC 3339 format.

            format: date-time

        - `BetaGoogleManagedProjectStorageRegionFailed object`

          The region stopped retrying verification before the configured bucket passed. To restart verification, send the region a bucket again. It can be the same bucket.

          - `type: "failed"`

            default: failed

          - `effective_bucket: BetaGoogleManagedProjectEffectiveBucket or null`

            The bucket that the region applies now. While a replacement bucket is `pending` or `failed`, this is the previous bucket. `null` when the region applies no bucket.

          - `failed_checks: array of BetaGoogleManagedProjectStorageFailedCheck`

            The checks that the last reported verification attempt failed.

            - `check: "bucket_settings" or "deletion_policy" or "encryption" or 8 more`

              Which check failed, such as `label_mismatch` or `grant_mismatch`. Anthropic may add values.

            - `message: string`

              What failed and, where you can fix it, what to change.

            - `role: "ingest" or "maintenance" or "media_erasure" or 2 more or null`

              On a check about one of the accounts that Anthropic uses to reach the bucket, that account's kind of access, such as `ingest`. `null` on any other check. Anthropic may add values.

        - `BetaGoogleManagedProjectStorageRegionSuspended object`

          Anthropic has withdrawn or paused its approval of customer-owned storage for this project, so the region does not apply the control.

          - `type: "suspended"`

            default: suspended

          - `effective_bucket: BetaGoogleManagedProjectEffectiveBucket or null`

            The bucket that the region applies now. While a replacement bucket is `pending` or `failed`, this is the previous bucket. `null` when the region applies no bucket.

  - `updated_at: string`

    When an update last changed a control, or a region's status last changed, in RFC 3339 format. A region that starts or stops reading `suspended`, a change to `last_checked_at` alone, and the removal of a retired entry do not count.

    format: date-time

### Errors

Any method can also return the general [HTTP errors](https://platform.claude.com/docs/en/api/errors?sdk=http).

Each code below is the value of `error.details.error_code` in the response body.

- `cmek_not_approved` (HTTP status 400)

  Anthropic has not approved customer-managed encryption keys for the organization, project or user profile this request applies to, or has paused or withdrawn its approval. If you did not expect this, contact Anthropic.

- `external_key_not_found` (HTTP status 400)

  The organization has no active External Key with this ID. The message names the field.

- `external_key_provider_mismatch` (HTTP status 400)

  The External Key is held by a key management service that this endpoint does not take. The message names the field and the service it takes.

- `gcp_project_not_verified` (HTTP status 400)

  The organization has not proved that it owns the Google Cloud project that holds the key or bucket. The message names the field.

- `key_profile_mismatch` (HTTP status 400)

  After this request, the External Key and the Workspace would not have the same user profile. A key and its Workspace must have the same user profile, or both have none.

- `organization_not_eligible` (HTTP status 400)

  The feature isn't offered to this organization. The error's `message` names the kind of organization or, when it names none, says to contact your Anthropic account team.

- `region_not_supported` (HTTP status 400)

  The request names a region code that the control does not take from this organization. The message names the field.

- `storage_not_approved` (HTTP status 400)

  Anthropic has not approved keeping data in a customer-owned storage bucket for the organization, project or user profile this request applies to, or has paused or withdrawn its approval. If you did not expect this, contact Anthropic.

- `sandbox_egress_restricted` (HTTP status 403)

  The request came from a Claude sandbox with restricted network access, which is not allowed to make this request. Send it from outside the sandbox, or from a sandbox with unrestricted network access.

- `gcp_project_controlled_by_another_organization` (HTTP status 409)

  Another organization has data controls turned on for this Google Cloud project, or turned them off recently. The message says how long to wait.

- `storage_in_use` (HTTP status 409)

  The bucket is already in use, or was in use recently. Name a different bucket.

- `authorization_check_unavailable` (HTTP status 503)

  One of the organization's approvals from Anthropic could not be read right now, so nothing was done. Retry, after the `Retry-After` delay if the response gives one.

### Example

```bash
curl https://api.anthropic.com/v1/organizations/providers/google/projects/$PROJECT_NUMBER/data_controls \
    -H 'Content-Type: application/json' \
    -H 'anthropic-version: 2026-10-21' \
    -H 'anthropic-beta: google-managed-data-controls-2026-09-01' \
    -H "Authorization: Bearer $ANTHROPIC_API_KEY" \
    -d '{}'
```

#### Response (200)

```json
{
  "cmek": {
    "retired_keys": [
      {
        "expires_at": "2019-12-27T18:11:19.117Z",
        "external_key_id": "ekey_01SDCCSbTxrXDpWc1phhtcfK",
        "region": "us"
      }
    ],
    "type": "disabled"
  },
  "project_number": "123456789012",
  "storage": {
    "retired_buckets": [
      {
        "bucket_name": "bucket_name",
        "expires_at": "2019-12-27T18:11:19.117Z",
        "project_number": "project_number",
        "region": "us"
      }
    ],
    "type": "disabled"
  },
  "type": "google_managed_project_data_controls",
  "updated_at": "2019-12-27T18:11:19.117Z"
}
```

## Domain types

### Beta Google Managed Project Bucket Reference

- `BetaGoogleManagedProjectBucketReference object`

  A Cloud Storage bucket, named by the project that holds it and by its own name.

  - `bucket_name: string`

    The bucket's Cloud Storage name.

  - `project_number: string`

    The number of the Google Cloud project that holds the bucket, in decimal.

### Beta Google Managed Project CMEK Control

- `BetaGoogleManagedProjectCMEKControl = BetaGoogleManagedProjectCMEKDisabled or BetaGoogleManagedProjectCMEKEnabled`

  The customer-managed encryption key control: the key in your Google Cloud KMS that is set for each region. It covers the project's requests that name no user profile, or a user profile that has no key of its own for the project.

  - `BetaGoogleManagedProjectCMEKDisabled object`

    The control is off and has no keys.

    - `type: "disabled"`

      default: disabled

    - `retired_keys: array of BetaGoogleManagedProjectRetiredKey`

      Keys that a region has retired, earliest `expires_at` first.

      - `expires_at: string`

        When this entry is removed, in RFC 3339 format.

        format: date-time

      - `external_key_id: string`

        The ID of the retired External Key (`ekey_...`).

      - `region: string`

        The code of the region that retired the key.

  - `BetaGoogleManagedProjectCMEKEnabled object`

    The control is on and has a key for at least one region.

    - `type: "enabled"`

      default: enabled

    - `external_key_ids: map[string]`

      The ID of the External Key configured for each region (`ekey_...`), keyed by region code. A region with no key is left out.

    - `retired_keys: array of BetaGoogleManagedProjectRetiredKey`

      Keys that a region has retired, earliest `expires_at` first.

      - `expires_at: string`

        When this entry is removed, in RFC 3339 format.

        format: date-time

      - `external_key_id: string`

        The ID of the retired External Key (`ekey_...`).

      - `region: string`

        The code of the region that retired the key.

    - `status: map[BetaGoogleManagedProjectCMEKRegionStatus]`

      Each region's status for the control, keyed by region code. A region that your organization is not offered may have no entry, and Anthropic may add regions.

      - `BetaGoogleManagedProjectCMEKRegionNotConfigured object`

        No key is set for this region.

        - `type: "not_configured"`

          default: not_configured

        - `effective_external_key_id: string or null`

          The ID of the External Key that the region applies now (`ekey_...`). While a replacement key is `pending` or `failed`, this is the previous key. `null` when the region applies no key.

      - `BetaGoogleManagedProjectCMEKRegionPending object`

        The region is validating the configured key, or the key has passed validation and the region has not started to apply it.

        - `type: "pending"`

          default: pending

        - `effective_external_key_id: string or null`

          The ID of the External Key that the region applies now (`ekey_...`). While a replacement key is `pending` or `failed`, this is the previous key. `null` when the region applies no key.

        - `error: string or null`

          Why the latest validation attempt failed. `null` when no attempt has failed.

      - `BetaGoogleManagedProjectCMEKRegionActive object`

        The configured key passed validation, and the region applies it.

        - `type: "active"`

          default: active

        - `effective_external_key_id: string or null`

          The ID of the External Key that the region applies now (`ekey_...`). While a replacement key is `pending` or `failed`, this is the previous key. `null` when the region applies no key.

        - `error: string or null`

          Why Google Cloud KMS refused the region's latest use of the key. `null` when the region has no refusal to report. A `null` does not mean that the key works.

        - `last_checked_at: string or null`

          When the region last got a successful answer from Google Cloud KMS for the key, in RFC 3339 format. `null` when it has none to report.

          format: date-time

        - `validated_at: string`

          When the status last became `active`, in RFC 3339 format.

          format: date-time

      - `BetaGoogleManagedProjectCMEKRegionFailed object`

        The region stopped retrying validation before the configured key passed. To restart validation, send the region a key again. It can be the same key.

        - `type: "failed"`

          default: failed

        - `effective_external_key_id: string or null`

          The ID of the External Key that the region applies now (`ekey_...`). While a replacement key is `pending` or `failed`, this is the previous key. `null` when the region applies no key.

        - `error: string`

          Why the region cannot use the configured key.

      - `BetaGoogleManagedProjectCMEKRegionSuspended object`

        Anthropic has withdrawn or paused its approval of customer-managed keys for this project, so the region does not apply the control.

        - `type: "suspended"`

          default: suspended

        - `effective_external_key_id: string or null`

          The ID of the External Key that the region applies now (`ekey_...`). While a replacement key is `pending` or `failed`, this is the previous key. `null` when the region applies no key.

### Beta Google Managed Project CMEK Control Params

- `BetaGoogleManagedProjectCMEKControlParams = BetaGoogleManagedProjectCMEKDisabledParams or BetaGoogleManagedProjectCMEKEnabledParams`

  The customer-managed encryption key control. Leave it out to keep the control as it is. Send `cmek`, `storage`, or both.

  - `BetaGoogleManagedProjectCMEKDisabledParams object`

    Turns the control off and removes every region's key.

    - `type: "disabled"`

  - `BetaGoogleManagedProjectCMEKEnabledParams object`

    Turns the control on, or changes its keys while it is on.

    - `type: "enabled"`

    - `external_key_ids: optional map[string]`

      The External Key to use in each region, keyed by region code, such as `us` or `eu`. An External Key ID (`ekey_...`) sets that region's key, `null` removes it, and a region you leave out keeps its key. While the control is on, at least one region must have a key.

### Beta Google Managed Project CMEK Disabled

- `BetaGoogleManagedProjectCMEKDisabled object`

  The control is off and has no keys.

  - `type: "disabled"`

    default: disabled

  - `retired_keys: array of BetaGoogleManagedProjectRetiredKey`

    Keys that a region has retired, earliest `expires_at` first.

    - `expires_at: string`

      When this entry is removed, in RFC 3339 format.

      format: date-time

    - `external_key_id: string`

      The ID of the retired External Key (`ekey_...`).

    - `region: string`

      The code of the region that retired the key.

### Beta Google Managed Project CMEK Disabled Params

- `BetaGoogleManagedProjectCMEKDisabledParams object`

  Turns the control off and removes every region's key.

  - `type: "disabled"`

### Beta Google Managed Project CMEK Enabled

- `BetaGoogleManagedProjectCMEKEnabled object`

  The control is on and has a key for at least one region.

  - `type: "enabled"`

    default: enabled

  - `external_key_ids: map[string]`

    The ID of the External Key configured for each region (`ekey_...`), keyed by region code. A region with no key is left out.

  - `retired_keys: array of BetaGoogleManagedProjectRetiredKey`

    Keys that a region has retired, earliest `expires_at` first.

    - `expires_at: string`

      When this entry is removed, in RFC 3339 format.

      format: date-time

    - `external_key_id: string`

      The ID of the retired External Key (`ekey_...`).

    - `region: string`

      The code of the region that retired the key.

  - `status: map[BetaGoogleManagedProjectCMEKRegionStatus]`

    Each region's status for the control, keyed by region code. A region that your organization is not offered may have no entry, and Anthropic may add regions.

    - `BetaGoogleManagedProjectCMEKRegionNotConfigured object`

      No key is set for this region.

      - `type: "not_configured"`

        default: not_configured

      - `effective_external_key_id: string or null`

        The ID of the External Key that the region applies now (`ekey_...`). While a replacement key is `pending` or `failed`, this is the previous key. `null` when the region applies no key.

    - `BetaGoogleManagedProjectCMEKRegionPending object`

      The region is validating the configured key, or the key has passed validation and the region has not started to apply it.

      - `type: "pending"`

        default: pending

      - `effective_external_key_id: string or null`

        The ID of the External Key that the region applies now (`ekey_...`). While a replacement key is `pending` or `failed`, this is the previous key. `null` when the region applies no key.

      - `error: string or null`

        Why the latest validation attempt failed. `null` when no attempt has failed.

    - `BetaGoogleManagedProjectCMEKRegionActive object`

      The configured key passed validation, and the region applies it.

      - `type: "active"`

        default: active

      - `effective_external_key_id: string or null`

        The ID of the External Key that the region applies now (`ekey_...`). While a replacement key is `pending` or `failed`, this is the previous key. `null` when the region applies no key.

      - `error: string or null`

        Why Google Cloud KMS refused the region's latest use of the key. `null` when the region has no refusal to report. A `null` does not mean that the key works.

      - `last_checked_at: string or null`

        When the region last got a successful answer from Google Cloud KMS for the key, in RFC 3339 format. `null` when it has none to report.

        format: date-time

      - `validated_at: string`

        When the status last became `active`, in RFC 3339 format.

        format: date-time

    - `BetaGoogleManagedProjectCMEKRegionFailed object`

      The region stopped retrying validation before the configured key passed. To restart validation, send the region a key again. It can be the same key.

      - `type: "failed"`

        default: failed

      - `effective_external_key_id: string or null`

        The ID of the External Key that the region applies now (`ekey_...`). While a replacement key is `pending` or `failed`, this is the previous key. `null` when the region applies no key.

      - `error: string`

        Why the region cannot use the configured key.

    - `BetaGoogleManagedProjectCMEKRegionSuspended object`

      Anthropic has withdrawn or paused its approval of customer-managed keys for this project, so the region does not apply the control.

      - `type: "suspended"`

        default: suspended

      - `effective_external_key_id: string or null`

        The ID of the External Key that the region applies now (`ekey_...`). While a replacement key is `pending` or `failed`, this is the previous key. `null` when the region applies no key.

### Beta Google Managed Project CMEK Enabled Params

- `BetaGoogleManagedProjectCMEKEnabledParams object`

  Turns the control on, or changes its keys while it is on.

  - `type: "enabled"`

  - `external_key_ids: optional map[string]`

    The External Key to use in each region, keyed by region code, such as `us` or `eu`. An External Key ID (`ekey_...`) sets that region's key, `null` removes it, and a region you leave out keeps its key. While the control is on, at least one region must have a key.

### Beta Google Managed Project CMEK Region Active

- `BetaGoogleManagedProjectCMEKRegionActive object`

  The configured key passed validation, and the region applies it.

  - `type: "active"`

    default: active

  - `effective_external_key_id: string or null`

    The ID of the External Key that the region applies now (`ekey_...`). While a replacement key is `pending` or `failed`, this is the previous key. `null` when the region applies no key.

  - `error: string or null`

    Why Google Cloud KMS refused the region's latest use of the key. `null` when the region has no refusal to report. A `null` does not mean that the key works.

  - `last_checked_at: string or null`

    When the region last got a successful answer from Google Cloud KMS for the key, in RFC 3339 format. `null` when it has none to report.

    format: date-time

  - `validated_at: string`

    When the status last became `active`, in RFC 3339 format.

    format: date-time

### Beta Google Managed Project CMEK Region Failed

- `BetaGoogleManagedProjectCMEKRegionFailed object`

  The region stopped retrying validation before the configured key passed. To restart validation, send the region a key again. It can be the same key.

  - `type: "failed"`

    default: failed

  - `effective_external_key_id: string or null`

    The ID of the External Key that the region applies now (`ekey_...`). While a replacement key is `pending` or `failed`, this is the previous key. `null` when the region applies no key.

  - `error: string`

    Why the region cannot use the configured key.

### Beta Google Managed Project CMEK Region Not Configured

- `BetaGoogleManagedProjectCMEKRegionNotConfigured object`

  No key is set for this region.

  - `type: "not_configured"`

    default: not_configured

  - `effective_external_key_id: string or null`

    The ID of the External Key that the region applies now (`ekey_...`). While a replacement key is `pending` or `failed`, this is the previous key. `null` when the region applies no key.

### Beta Google Managed Project CMEK Region Pending

- `BetaGoogleManagedProjectCMEKRegionPending object`

  The region is validating the configured key, or the key has passed validation and the region has not started to apply it.

  - `type: "pending"`

    default: pending

  - `effective_external_key_id: string or null`

    The ID of the External Key that the region applies now (`ekey_...`). While a replacement key is `pending` or `failed`, this is the previous key. `null` when the region applies no key.

  - `error: string or null`

    Why the latest validation attempt failed. `null` when no attempt has failed.

### Beta Google Managed Project CMEK Region Status

- `BetaGoogleManagedProjectCMEKRegionStatus = BetaGoogleManagedProjectCMEKRegionNotConfigured or BetaGoogleManagedProjectCMEKRegionPending or BetaGoogleManagedProjectCMEKRegionActive or 2 more`

  - `BetaGoogleManagedProjectCMEKRegionNotConfigured object`

    No key is set for this region.

    - `type: "not_configured"`

      default: not_configured

    - `effective_external_key_id: string or null`

      The ID of the External Key that the region applies now (`ekey_...`). While a replacement key is `pending` or `failed`, this is the previous key. `null` when the region applies no key.

  - `BetaGoogleManagedProjectCMEKRegionPending object`

    The region is validating the configured key, or the key has passed validation and the region has not started to apply it.

    - `type: "pending"`

      default: pending

    - `effective_external_key_id: string or null`

      The ID of the External Key that the region applies now (`ekey_...`). While a replacement key is `pending` or `failed`, this is the previous key. `null` when the region applies no key.

    - `error: string or null`

      Why the latest validation attempt failed. `null` when no attempt has failed.

  - `BetaGoogleManagedProjectCMEKRegionActive object`

    The configured key passed validation, and the region applies it.

    - `type: "active"`

      default: active

    - `effective_external_key_id: string or null`

      The ID of the External Key that the region applies now (`ekey_...`). While a replacement key is `pending` or `failed`, this is the previous key. `null` when the region applies no key.

    - `error: string or null`

      Why Google Cloud KMS refused the region's latest use of the key. `null` when the region has no refusal to report. A `null` does not mean that the key works.

    - `last_checked_at: string or null`

      When the region last got a successful answer from Google Cloud KMS for the key, in RFC 3339 format. `null` when it has none to report.

      format: date-time

    - `validated_at: string`

      When the status last became `active`, in RFC 3339 format.

      format: date-time

  - `BetaGoogleManagedProjectCMEKRegionFailed object`

    The region stopped retrying validation before the configured key passed. To restart validation, send the region a key again. It can be the same key.

    - `type: "failed"`

      default: failed

    - `effective_external_key_id: string or null`

      The ID of the External Key that the region applies now (`ekey_...`). While a replacement key is `pending` or `failed`, this is the previous key. `null` when the region applies no key.

    - `error: string`

      Why the region cannot use the configured key.

  - `BetaGoogleManagedProjectCMEKRegionSuspended object`

    Anthropic has withdrawn or paused its approval of customer-managed keys for this project, so the region does not apply the control.

    - `type: "suspended"`

      default: suspended

    - `effective_external_key_id: string or null`

      The ID of the External Key that the region applies now (`ekey_...`). While a replacement key is `pending` or `failed`, this is the previous key. `null` when the region applies no key.

### Beta Google Managed Project CMEK Region Suspended

- `BetaGoogleManagedProjectCMEKRegionSuspended object`

  Anthropic has withdrawn or paused its approval of customer-managed keys for this project, so the region does not apply the control.

  - `type: "suspended"`

    default: suspended

  - `effective_external_key_id: string or null`

    The ID of the External Key that the region applies now (`ekey_...`). While a replacement key is `pending` or `failed`, this is the previous key. `null` when the region applies no key.

### Beta Google Managed Project Data Controls

- `BetaGoogleManagedProjectDataControls object`

  A Google Cloud project's encryption key and storage bucket settings for Claude on Google Cloud's Agent Platform. Your organization has one of these objects for each Google Cloud project that it has proved it owns. You can read and update it, but not create or delete it. Keys and buckets are set for each region. A request's region depends on the Google endpoint it is sent to: `us` is the US multi-region endpoint and the regional endpoint of every location whose name starts with `us-`, `eu` is the EU multi-region endpoint and the regional endpoint of every location whose name starts with `europe-`, `sg` is the `asia-southeast1` regional endpoint, and `global` is the global endpoint, wherever Google serves the request. Anthropic may add regions.

  - `type: "google_managed_project_data_controls"`

    Object type. Always `google_managed_project_data_controls`.

    default: google_managed_project_data_controls

  - `cmek: BetaGoogleManagedProjectCMEKControl`

    The customer-managed encryption key control: the key in your Google Cloud KMS that is set for each region. It covers the project's requests that name no user profile, or a user profile that has no key of its own for the project.

    - `BetaGoogleManagedProjectCMEKDisabled object`

      The control is off and has no keys.

      - `type: "disabled"`

        default: disabled

      - `retired_keys: array of BetaGoogleManagedProjectRetiredKey`

        Keys that a region has retired, earliest `expires_at` first.

        - `expires_at: string`

          When this entry is removed, in RFC 3339 format.

          format: date-time

        - `external_key_id: string`

          The ID of the retired External Key (`ekey_...`).

        - `region: string`

          The code of the region that retired the key.

    - `BetaGoogleManagedProjectCMEKEnabled object`

      The control is on and has a key for at least one region.

      - `type: "enabled"`

        default: enabled

      - `external_key_ids: map[string]`

        The ID of the External Key configured for each region (`ekey_...`), keyed by region code. A region with no key is left out.

      - `retired_keys: array of BetaGoogleManagedProjectRetiredKey`

        Keys that a region has retired, earliest `expires_at` first.

        - `expires_at: string`

          When this entry is removed, in RFC 3339 format.

          format: date-time

        - `external_key_id: string`

          The ID of the retired External Key (`ekey_...`).

        - `region: string`

          The code of the region that retired the key.

      - `status: map[BetaGoogleManagedProjectCMEKRegionStatus]`

        Each region's status for the control, keyed by region code. A region that your organization is not offered may have no entry, and Anthropic may add regions.

        - `BetaGoogleManagedProjectCMEKRegionNotConfigured object`

          No key is set for this region.

          - `type: "not_configured"`

            default: not_configured

          - `effective_external_key_id: string or null`

            The ID of the External Key that the region applies now (`ekey_...`). While a replacement key is `pending` or `failed`, this is the previous key. `null` when the region applies no key.

        - `BetaGoogleManagedProjectCMEKRegionPending object`

          The region is validating the configured key, or the key has passed validation and the region has not started to apply it.

          - `type: "pending"`

            default: pending

          - `effective_external_key_id: string or null`

            The ID of the External Key that the region applies now (`ekey_...`). While a replacement key is `pending` or `failed`, this is the previous key. `null` when the region applies no key.

          - `error: string or null`

            Why the latest validation attempt failed. `null` when no attempt has failed.

        - `BetaGoogleManagedProjectCMEKRegionActive object`

          The configured key passed validation, and the region applies it.

          - `type: "active"`

            default: active

          - `effective_external_key_id: string or null`

            The ID of the External Key that the region applies now (`ekey_...`). While a replacement key is `pending` or `failed`, this is the previous key. `null` when the region applies no key.

          - `error: string or null`

            Why Google Cloud KMS refused the region's latest use of the key. `null` when the region has no refusal to report. A `null` does not mean that the key works.

          - `last_checked_at: string or null`

            When the region last got a successful answer from Google Cloud KMS for the key, in RFC 3339 format. `null` when it has none to report.

            format: date-time

          - `validated_at: string`

            When the status last became `active`, in RFC 3339 format.

            format: date-time

        - `BetaGoogleManagedProjectCMEKRegionFailed object`

          The region stopped retrying validation before the configured key passed. To restart validation, send the region a key again. It can be the same key.

          - `type: "failed"`

            default: failed

          - `effective_external_key_id: string or null`

            The ID of the External Key that the region applies now (`ekey_...`). While a replacement key is `pending` or `failed`, this is the previous key. `null` when the region applies no key.

          - `error: string`

            Why the region cannot use the configured key.

        - `BetaGoogleManagedProjectCMEKRegionSuspended object`

          Anthropic has withdrawn or paused its approval of customer-managed keys for this project, so the region does not apply the control.

          - `type: "suspended"`

            default: suspended

          - `effective_external_key_id: string or null`

            The ID of the External Key that the region applies now (`ekey_...`). While a replacement key is `pending` or `failed`, this is the previous key. `null` when the region applies no key.

  - `project_number: string`

    The number of the Google Cloud project that these controls belong to, in decimal.

  - `storage: BetaGoogleManagedProjectStorageControl`

    The customer-owned storage control: your Cloud Storage bucket that is set for each region. It covers the project's requests that name no user profile, or a user profile that has no bucket of its own for the project.

    - `BetaGoogleManagedProjectStorageDisabled object`

      The control is off and has no buckets.

      - `type: "disabled"`

        default: disabled

      - `retired_buckets: array of BetaGoogleManagedProjectRetiredBucket`

        Buckets that a region has retired, earliest `expires_at` first.

        - `bucket_name: string`

          The bucket's Cloud Storage name.

        - `expires_at: string`

          When this entry is removed, in RFC 3339 format.

          format: date-time

        - `project_number: string`

          The number of the Google Cloud project that holds the bucket, in decimal.

        - `region: string`

          The code of the region that retired the bucket.

    - `BetaGoogleManagedProjectStorageEnabled object`

      The control is on and has a bucket for at least one region.

      - `type: "enabled"`

        default: enabled

      - `buckets: map[BetaGoogleManagedProjectStorageBucket]`

        The bucket configured for each region, keyed by region code. A region with no bucket is left out.

        - `bucket_name: string`

          The bucket's Cloud Storage name.

        - `kms_key_name: string or null`

          The resource name of the Cloud KMS key that the bucket encrypts objects under by default. `null` until the region has confirmed the bucket, and when the bucket has no default key.

        - `location: string or null`

          The bucket's location, as Cloud Storage reports it. `null` until the region has confirmed the bucket.

        - `project_id: string or null`

          The ID of the project that holds the bucket. `null` until the region has confirmed the bucket.

        - `project_number: string`

          The number of the Google Cloud project that holds the bucket, in decimal.

      - `retired_buckets: array of BetaGoogleManagedProjectRetiredBucket`

        Buckets that a region has retired, earliest `expires_at` first.

        - `bucket_name: string`

          The bucket's Cloud Storage name.

        - `expires_at: string`

          When this entry is removed, in RFC 3339 format.

          format: date-time

        - `project_number: string`

          The number of the Google Cloud project that holds the bucket, in decimal.

        - `region: string`

          The code of the region that retired the bucket.

      - `status: map[BetaGoogleManagedProjectStorageRegionStatus]`

        Each region's status for the control, keyed by region code. A region that your organization is not offered may have no entry, and Anthropic may add regions.

        - `BetaGoogleManagedProjectStorageRegionNotConfigured object`

          No bucket is set for this region.

          - `type: "not_configured"`

            default: not_configured

          - `effective_bucket: BetaGoogleManagedProjectEffectiveBucket or null`

            The bucket that the region applies now. While a replacement bucket is `pending` or `failed`, this is the previous bucket. `null` when the region applies no bucket.

            - `bucket_name: string`

              The bucket's Cloud Storage name.

            - `project_number: string`

              The number of the Google Cloud project that holds the bucket, in decimal.

        - `BetaGoogleManagedProjectStorageRegionPending object`

          The region is verifying the configured bucket.

          - `type: "pending"`

            default: pending

          - `effective_bucket: BetaGoogleManagedProjectEffectiveBucket or null`

            The bucket that the region applies now. While a replacement bucket is `pending` or `failed`, this is the previous bucket. `null` when the region applies no bucket.

          - `failed_checks: array of BetaGoogleManagedProjectStorageFailedCheck`

            The checks that the latest reported verification attempt failed. Empty when none has failed.

            - `check: "bucket_settings" or "deletion_policy" or "encryption" or 8 more`

              Which check failed, such as `label_mismatch` or `grant_mismatch`. Anthropic may add values.

              - `"bucket_settings"`

              - `"deletion_policy"`

              - `"encryption"`

              - `"grant_mismatch"`

              - `"kms_key_refused"`

              - `"label_mismatch"`

              - `"lifecycle_rules"`

              - `"location_mismatch"`

              - `"probe_failed"`

              - `"project_not_verified"`

              - `"versioning"`

            - `message: string`

              What failed and, where you can fix it, what to change.

            - `role: "ingest" or "maintenance" or "media_erasure" or 2 more or null`

              On a check about one of the accounts that Anthropic uses to reach the bucket, that account's kind of access, such as `ingest`. `null` on any other check. Anthropic may add values.

              - `"ingest"`

              - `"maintenance"`

              - `"media_erasure"`

              - `"read"`

              - `"verify"`

        - `BetaGoogleManagedProjectStorageRegionActive object`

          The configured bucket passed verification, and the region applies it.

          - `type: "active"`

            default: active

          - `effective_bucket: BetaGoogleManagedProjectEffectiveBucket or null`

            The bucket that the region applies now. While a replacement bucket is `pending` or `failed`, this is the previous bucket. `null` when the region applies no bucket.

          - `failed_checks: array of BetaGoogleManagedProjectStorageFailedCheck`

            The checks that the latest reported daily verification failed. Empty when it passed.

            - `check: "bucket_settings" or "deletion_policy" or "encryption" or 8 more`

              Which check failed, such as `label_mismatch` or `grant_mismatch`. Anthropic may add values.

            - `message: string`

              What failed and, where you can fix it, what to change.

            - `role: "ingest" or "maintenance" or "media_erasure" or 2 more or null`

              On a check about one of the accounts that Anthropic uses to reach the bucket, that account's kind of access, such as `ingest`. `null` on any other check. Anthropic may add values.

          - `validated_at: string`

            When the status last became `active`, in RFC 3339 format.

            format: date-time

        - `BetaGoogleManagedProjectStorageRegionFailed object`

          The region stopped retrying verification before the configured bucket passed. To restart verification, send the region a bucket again. It can be the same bucket.

          - `type: "failed"`

            default: failed

          - `effective_bucket: BetaGoogleManagedProjectEffectiveBucket or null`

            The bucket that the region applies now. While a replacement bucket is `pending` or `failed`, this is the previous bucket. `null` when the region applies no bucket.

          - `failed_checks: array of BetaGoogleManagedProjectStorageFailedCheck`

            The checks that the last reported verification attempt failed.

            - `check: "bucket_settings" or "deletion_policy" or "encryption" or 8 more`

              Which check failed, such as `label_mismatch` or `grant_mismatch`. Anthropic may add values.

            - `message: string`

              What failed and, where you can fix it, what to change.

            - `role: "ingest" or "maintenance" or "media_erasure" or 2 more or null`

              On a check about one of the accounts that Anthropic uses to reach the bucket, that account's kind of access, such as `ingest`. `null` on any other check. Anthropic may add values.

        - `BetaGoogleManagedProjectStorageRegionSuspended object`

          Anthropic has withdrawn or paused its approval of customer-owned storage for this project, so the region does not apply the control.

          - `type: "suspended"`

            default: suspended

          - `effective_bucket: BetaGoogleManagedProjectEffectiveBucket or null`

            The bucket that the region applies now. While a replacement bucket is `pending` or `failed`, this is the previous bucket. `null` when the region applies no bucket.

  - `updated_at: string`

    When an update last changed a control, or a region's status last changed, in RFC 3339 format. A region that starts or stops reading `suspended`, a change to `last_checked_at` alone, and the removal of a retired entry do not count.

    format: date-time

### Beta Google Managed Project Effective Bucket

- `BetaGoogleManagedProjectEffectiveBucket object`

  A Cloud Storage bucket, named by the project that holds it and by its own name.

  - `bucket_name: string`

    The bucket's Cloud Storage name.

  - `project_number: string`

    The number of the Google Cloud project that holds the bucket, in decimal.

### Beta Google Managed Project Retired Bucket

- `BetaGoogleManagedProjectRetiredBucket object`

  A bucket that a region has retired. Until `expires_at`, keep the bucket and Anthropic's access to it as they were when the bucket passed verification.

  - `bucket_name: string`

    The bucket's Cloud Storage name.

  - `expires_at: string`

    When this entry is removed, in RFC 3339 format.

    format: date-time

  - `project_number: string`

    The number of the Google Cloud project that holds the bucket, in decimal.

  - `region: string`

    The code of the region that retired the bucket.

### Beta Google Managed Project Retired Key

- `BetaGoogleManagedProjectRetiredKey object`

  A key that a region has retired. Keep the key usable until `expires_at`.

  - `expires_at: string`

    When this entry is removed, in RFC 3339 format.

    format: date-time

  - `external_key_id: string`

    The ID of the retired External Key (`ekey_...`).

  - `region: string`

    The code of the region that retired the key.

### Beta Google Managed Project Storage Bucket

- `BetaGoogleManagedProjectStorageBucket object`

  The bucket configured for a region.

  - `bucket_name: string`

    The bucket's Cloud Storage name.

  - `kms_key_name: string or null`

    The resource name of the Cloud KMS key that the bucket encrypts objects under by default. `null` until the region has confirmed the bucket, and when the bucket has no default key.

  - `location: string or null`

    The bucket's location, as Cloud Storage reports it. `null` until the region has confirmed the bucket.

  - `project_id: string or null`

    The ID of the project that holds the bucket. `null` until the region has confirmed the bucket.

  - `project_number: string`

    The number of the Google Cloud project that holds the bucket, in decimal.

### Beta Google Managed Project Storage Control

- `BetaGoogleManagedProjectStorageControl = BetaGoogleManagedProjectStorageDisabled or BetaGoogleManagedProjectStorageEnabled`

  The customer-owned storage control: your Cloud Storage bucket that is set for each region. It covers the project's requests that name no user profile, or a user profile that has no bucket of its own for the project.

  - `BetaGoogleManagedProjectStorageDisabled object`

    The control is off and has no buckets.

    - `type: "disabled"`

      default: disabled

    - `retired_buckets: array of BetaGoogleManagedProjectRetiredBucket`

      Buckets that a region has retired, earliest `expires_at` first.

      - `bucket_name: string`

        The bucket's Cloud Storage name.

      - `expires_at: string`

        When this entry is removed, in RFC 3339 format.

        format: date-time

      - `project_number: string`

        The number of the Google Cloud project that holds the bucket, in decimal.

      - `region: string`

        The code of the region that retired the bucket.

  - `BetaGoogleManagedProjectStorageEnabled object`

    The control is on and has a bucket for at least one region.

    - `type: "enabled"`

      default: enabled

    - `buckets: map[BetaGoogleManagedProjectStorageBucket]`

      The bucket configured for each region, keyed by region code. A region with no bucket is left out.

      - `bucket_name: string`

        The bucket's Cloud Storage name.

      - `kms_key_name: string or null`

        The resource name of the Cloud KMS key that the bucket encrypts objects under by default. `null` until the region has confirmed the bucket, and when the bucket has no default key.

      - `location: string or null`

        The bucket's location, as Cloud Storage reports it. `null` until the region has confirmed the bucket.

      - `project_id: string or null`

        The ID of the project that holds the bucket. `null` until the region has confirmed the bucket.

      - `project_number: string`

        The number of the Google Cloud project that holds the bucket, in decimal.

    - `retired_buckets: array of BetaGoogleManagedProjectRetiredBucket`

      Buckets that a region has retired, earliest `expires_at` first.

      - `bucket_name: string`

        The bucket's Cloud Storage name.

      - `expires_at: string`

        When this entry is removed, in RFC 3339 format.

        format: date-time

      - `project_number: string`

        The number of the Google Cloud project that holds the bucket, in decimal.

      - `region: string`

        The code of the region that retired the bucket.

    - `status: map[BetaGoogleManagedProjectStorageRegionStatus]`

      Each region's status for the control, keyed by region code. A region that your organization is not offered may have no entry, and Anthropic may add regions.

      - `BetaGoogleManagedProjectStorageRegionNotConfigured object`

        No bucket is set for this region.

        - `type: "not_configured"`

          default: not_configured

        - `effective_bucket: BetaGoogleManagedProjectEffectiveBucket or null`

          The bucket that the region applies now. While a replacement bucket is `pending` or `failed`, this is the previous bucket. `null` when the region applies no bucket.

          - `bucket_name: string`

            The bucket's Cloud Storage name.

          - `project_number: string`

            The number of the Google Cloud project that holds the bucket, in decimal.

      - `BetaGoogleManagedProjectStorageRegionPending object`

        The region is verifying the configured bucket.

        - `type: "pending"`

          default: pending

        - `effective_bucket: BetaGoogleManagedProjectEffectiveBucket or null`

          The bucket that the region applies now. While a replacement bucket is `pending` or `failed`, this is the previous bucket. `null` when the region applies no bucket.

        - `failed_checks: array of BetaGoogleManagedProjectStorageFailedCheck`

          The checks that the latest reported verification attempt failed. Empty when none has failed.

          - `check: "bucket_settings" or "deletion_policy" or "encryption" or 8 more`

            Which check failed, such as `label_mismatch` or `grant_mismatch`. Anthropic may add values.

            - `"bucket_settings"`

            - `"deletion_policy"`

            - `"encryption"`

            - `"grant_mismatch"`

            - `"kms_key_refused"`

            - `"label_mismatch"`

            - `"lifecycle_rules"`

            - `"location_mismatch"`

            - `"probe_failed"`

            - `"project_not_verified"`

            - `"versioning"`

          - `message: string`

            What failed and, where you can fix it, what to change.

          - `role: "ingest" or "maintenance" or "media_erasure" or 2 more or null`

            On a check about one of the accounts that Anthropic uses to reach the bucket, that account's kind of access, such as `ingest`. `null` on any other check. Anthropic may add values.

            - `"ingest"`

            - `"maintenance"`

            - `"media_erasure"`

            - `"read"`

            - `"verify"`

      - `BetaGoogleManagedProjectStorageRegionActive object`

        The configured bucket passed verification, and the region applies it.

        - `type: "active"`

          default: active

        - `effective_bucket: BetaGoogleManagedProjectEffectiveBucket or null`

          The bucket that the region applies now. While a replacement bucket is `pending` or `failed`, this is the previous bucket. `null` when the region applies no bucket.

        - `failed_checks: array of BetaGoogleManagedProjectStorageFailedCheck`

          The checks that the latest reported daily verification failed. Empty when it passed.

          - `check: "bucket_settings" or "deletion_policy" or "encryption" or 8 more`

            Which check failed, such as `label_mismatch` or `grant_mismatch`. Anthropic may add values.

          - `message: string`

            What failed and, where you can fix it, what to change.

          - `role: "ingest" or "maintenance" or "media_erasure" or 2 more or null`

            On a check about one of the accounts that Anthropic uses to reach the bucket, that account's kind of access, such as `ingest`. `null` on any other check. Anthropic may add values.

        - `validated_at: string`

          When the status last became `active`, in RFC 3339 format.

          format: date-time

      - `BetaGoogleManagedProjectStorageRegionFailed object`

        The region stopped retrying verification before the configured bucket passed. To restart verification, send the region a bucket again. It can be the same bucket.

        - `type: "failed"`

          default: failed

        - `effective_bucket: BetaGoogleManagedProjectEffectiveBucket or null`

          The bucket that the region applies now. While a replacement bucket is `pending` or `failed`, this is the previous bucket. `null` when the region applies no bucket.

        - `failed_checks: array of BetaGoogleManagedProjectStorageFailedCheck`

          The checks that the last reported verification attempt failed.

          - `check: "bucket_settings" or "deletion_policy" or "encryption" or 8 more`

            Which check failed, such as `label_mismatch` or `grant_mismatch`. Anthropic may add values.

          - `message: string`

            What failed and, where you can fix it, what to change.

          - `role: "ingest" or "maintenance" or "media_erasure" or 2 more or null`

            On a check about one of the accounts that Anthropic uses to reach the bucket, that account's kind of access, such as `ingest`. `null` on any other check. Anthropic may add values.

      - `BetaGoogleManagedProjectStorageRegionSuspended object`

        Anthropic has withdrawn or paused its approval of customer-owned storage for this project, so the region does not apply the control.

        - `type: "suspended"`

          default: suspended

        - `effective_bucket: BetaGoogleManagedProjectEffectiveBucket or null`

          The bucket that the region applies now. While a replacement bucket is `pending` or `failed`, this is the previous bucket. `null` when the region applies no bucket.

### Beta Google Managed Project Storage Control Params

- `BetaGoogleManagedProjectStorageControlParams = BetaGoogleManagedProjectStorageDisabledParams or BetaGoogleManagedProjectStorageEnabledParams`

  The customer-owned storage control. Leave it out to keep the control as it is. Send `cmek`, `storage`, or both.

  - `BetaGoogleManagedProjectStorageDisabledParams object`

    Turns the control off and removes every region's bucket.

    - `type: "disabled"`

  - `BetaGoogleManagedProjectStorageEnabledParams object`

    Turns the control on, or changes its buckets while it is on.

    - `type: "enabled"`

    - `buckets: optional map[BetaGoogleManagedProjectBucketReference]`

      The bucket to use in each region, keyed by region code, such as `us` or `eu`. An object with `project_number` and `bucket_name` sets that region's bucket, `null` removes it, and a region you leave out keeps its bucket. A bucket can serve only one region. While the control is on, at least one region must have a bucket.

      - `bucket_name: string`

        The bucket's Cloud Storage name.

      - `project_number: string`

        The number of the Google Cloud project that holds the bucket, in decimal.

### Beta Google Managed Project Storage Disabled

- `BetaGoogleManagedProjectStorageDisabled object`

  The control is off and has no buckets.

  - `type: "disabled"`

    default: disabled

  - `retired_buckets: array of BetaGoogleManagedProjectRetiredBucket`

    Buckets that a region has retired, earliest `expires_at` first.

    - `bucket_name: string`

      The bucket's Cloud Storage name.

    - `expires_at: string`

      When this entry is removed, in RFC 3339 format.

      format: date-time

    - `project_number: string`

      The number of the Google Cloud project that holds the bucket, in decimal.

    - `region: string`

      The code of the region that retired the bucket.

### Beta Google Managed Project Storage Disabled Params

- `BetaGoogleManagedProjectStorageDisabledParams object`

  Turns the control off and removes every region's bucket.

  - `type: "disabled"`

### Beta Google Managed Project Storage Enabled

- `BetaGoogleManagedProjectStorageEnabled object`

  The control is on and has a bucket for at least one region.

  - `type: "enabled"`

    default: enabled

  - `buckets: map[BetaGoogleManagedProjectStorageBucket]`

    The bucket configured for each region, keyed by region code. A region with no bucket is left out.

    - `bucket_name: string`

      The bucket's Cloud Storage name.

    - `kms_key_name: string or null`

      The resource name of the Cloud KMS key that the bucket encrypts objects under by default. `null` until the region has confirmed the bucket, and when the bucket has no default key.

    - `location: string or null`

      The bucket's location, as Cloud Storage reports it. `null` until the region has confirmed the bucket.

    - `project_id: string or null`

      The ID of the project that holds the bucket. `null` until the region has confirmed the bucket.

    - `project_number: string`

      The number of the Google Cloud project that holds the bucket, in decimal.

  - `retired_buckets: array of BetaGoogleManagedProjectRetiredBucket`

    Buckets that a region has retired, earliest `expires_at` first.

    - `bucket_name: string`

      The bucket's Cloud Storage name.

    - `expires_at: string`

      When this entry is removed, in RFC 3339 format.

      format: date-time

    - `project_number: string`

      The number of the Google Cloud project that holds the bucket, in decimal.

    - `region: string`

      The code of the region that retired the bucket.

  - `status: map[BetaGoogleManagedProjectStorageRegionStatus]`

    Each region's status for the control, keyed by region code. A region that your organization is not offered may have no entry, and Anthropic may add regions.

    - `BetaGoogleManagedProjectStorageRegionNotConfigured object`

      No bucket is set for this region.

      - `type: "not_configured"`

        default: not_configured

      - `effective_bucket: BetaGoogleManagedProjectEffectiveBucket or null`

        The bucket that the region applies now. While a replacement bucket is `pending` or `failed`, this is the previous bucket. `null` when the region applies no bucket.

        - `bucket_name: string`

          The bucket's Cloud Storage name.

        - `project_number: string`

          The number of the Google Cloud project that holds the bucket, in decimal.

    - `BetaGoogleManagedProjectStorageRegionPending object`

      The region is verifying the configured bucket.

      - `type: "pending"`

        default: pending

      - `effective_bucket: BetaGoogleManagedProjectEffectiveBucket or null`

        The bucket that the region applies now. While a replacement bucket is `pending` or `failed`, this is the previous bucket. `null` when the region applies no bucket.

      - `failed_checks: array of BetaGoogleManagedProjectStorageFailedCheck`

        The checks that the latest reported verification attempt failed. Empty when none has failed.

        - `check: "bucket_settings" or "deletion_policy" or "encryption" or 8 more`

          Which check failed, such as `label_mismatch` or `grant_mismatch`. Anthropic may add values.

          - `"bucket_settings"`

          - `"deletion_policy"`

          - `"encryption"`

          - `"grant_mismatch"`

          - `"kms_key_refused"`

          - `"label_mismatch"`

          - `"lifecycle_rules"`

          - `"location_mismatch"`

          - `"probe_failed"`

          - `"project_not_verified"`

          - `"versioning"`

        - `message: string`

          What failed and, where you can fix it, what to change.

        - `role: "ingest" or "maintenance" or "media_erasure" or 2 more or null`

          On a check about one of the accounts that Anthropic uses to reach the bucket, that account's kind of access, such as `ingest`. `null` on any other check. Anthropic may add values.

          - `"ingest"`

          - `"maintenance"`

          - `"media_erasure"`

          - `"read"`

          - `"verify"`

    - `BetaGoogleManagedProjectStorageRegionActive object`

      The configured bucket passed verification, and the region applies it.

      - `type: "active"`

        default: active

      - `effective_bucket: BetaGoogleManagedProjectEffectiveBucket or null`

        The bucket that the region applies now. While a replacement bucket is `pending` or `failed`, this is the previous bucket. `null` when the region applies no bucket.

      - `failed_checks: array of BetaGoogleManagedProjectStorageFailedCheck`

        The checks that the latest reported daily verification failed. Empty when it passed.

        - `check: "bucket_settings" or "deletion_policy" or "encryption" or 8 more`

          Which check failed, such as `label_mismatch` or `grant_mismatch`. Anthropic may add values.

        - `message: string`

          What failed and, where you can fix it, what to change.

        - `role: "ingest" or "maintenance" or "media_erasure" or 2 more or null`

          On a check about one of the accounts that Anthropic uses to reach the bucket, that account's kind of access, such as `ingest`. `null` on any other check. Anthropic may add values.

      - `validated_at: string`

        When the status last became `active`, in RFC 3339 format.

        format: date-time

    - `BetaGoogleManagedProjectStorageRegionFailed object`

      The region stopped retrying verification before the configured bucket passed. To restart verification, send the region a bucket again. It can be the same bucket.

      - `type: "failed"`

        default: failed

      - `effective_bucket: BetaGoogleManagedProjectEffectiveBucket or null`

        The bucket that the region applies now. While a replacement bucket is `pending` or `failed`, this is the previous bucket. `null` when the region applies no bucket.

      - `failed_checks: array of BetaGoogleManagedProjectStorageFailedCheck`

        The checks that the last reported verification attempt failed.

        - `check: "bucket_settings" or "deletion_policy" or "encryption" or 8 more`

          Which check failed, such as `label_mismatch` or `grant_mismatch`. Anthropic may add values.

        - `message: string`

          What failed and, where you can fix it, what to change.

        - `role: "ingest" or "maintenance" or "media_erasure" or 2 more or null`

          On a check about one of the accounts that Anthropic uses to reach the bucket, that account's kind of access, such as `ingest`. `null` on any other check. Anthropic may add values.

    - `BetaGoogleManagedProjectStorageRegionSuspended object`

      Anthropic has withdrawn or paused its approval of customer-owned storage for this project, so the region does not apply the control.

      - `type: "suspended"`

        default: suspended

      - `effective_bucket: BetaGoogleManagedProjectEffectiveBucket or null`

        The bucket that the region applies now. While a replacement bucket is `pending` or `failed`, this is the previous bucket. `null` when the region applies no bucket.

### Beta Google Managed Project Storage Enabled Params

- `BetaGoogleManagedProjectStorageEnabledParams object`

  Turns the control on, or changes its buckets while it is on.

  - `type: "enabled"`

  - `buckets: optional map[BetaGoogleManagedProjectBucketReference]`

    The bucket to use in each region, keyed by region code, such as `us` or `eu`. An object with `project_number` and `bucket_name` sets that region's bucket, `null` removes it, and a region you leave out keeps its bucket. A bucket can serve only one region. While the control is on, at least one region must have a bucket.

    - `bucket_name: string`

      The bucket's Cloud Storage name.

    - `project_number: string`

      The number of the Google Cloud project that holds the bucket, in decimal.

### Beta Google Managed Project Storage Failed Check

- `BetaGoogleManagedProjectStorageFailedCheck object`

  One check that a verification attempt failed.

  - `check: "bucket_settings" or "deletion_policy" or "encryption" or 8 more`

    Which check failed, such as `label_mismatch` or `grant_mismatch`. Anthropic may add values.

    - `"bucket_settings"`

    - `"deletion_policy"`

    - `"encryption"`

    - `"grant_mismatch"`

    - `"kms_key_refused"`

    - `"label_mismatch"`

    - `"lifecycle_rules"`

    - `"location_mismatch"`

    - `"probe_failed"`

    - `"project_not_verified"`

    - `"versioning"`

  - `message: string`

    What failed and, where you can fix it, what to change.

  - `role: "ingest" or "maintenance" or "media_erasure" or 2 more or null`

    On a check about one of the accounts that Anthropic uses to reach the bucket, that account's kind of access, such as `ingest`. `null` on any other check. Anthropic may add values.

    - `"ingest"`

    - `"maintenance"`

    - `"media_erasure"`

    - `"read"`

    - `"verify"`

### Beta Google Managed Project Storage Region Active

- `BetaGoogleManagedProjectStorageRegionActive object`

  The configured bucket passed verification, and the region applies it.

  - `type: "active"`

    default: active

  - `effective_bucket: BetaGoogleManagedProjectEffectiveBucket or null`

    The bucket that the region applies now. While a replacement bucket is `pending` or `failed`, this is the previous bucket. `null` when the region applies no bucket.

    - `bucket_name: string`

      The bucket's Cloud Storage name.

    - `project_number: string`

      The number of the Google Cloud project that holds the bucket, in decimal.

  - `failed_checks: array of BetaGoogleManagedProjectStorageFailedCheck`

    The checks that the latest reported daily verification failed. Empty when it passed.

    - `check: "bucket_settings" or "deletion_policy" or "encryption" or 8 more`

      Which check failed, such as `label_mismatch` or `grant_mismatch`. Anthropic may add values.

      - `"bucket_settings"`

      - `"deletion_policy"`

      - `"encryption"`

      - `"grant_mismatch"`

      - `"kms_key_refused"`

      - `"label_mismatch"`

      - `"lifecycle_rules"`

      - `"location_mismatch"`

      - `"probe_failed"`

      - `"project_not_verified"`

      - `"versioning"`

    - `message: string`

      What failed and, where you can fix it, what to change.

    - `role: "ingest" or "maintenance" or "media_erasure" or 2 more or null`

      On a check about one of the accounts that Anthropic uses to reach the bucket, that account's kind of access, such as `ingest`. `null` on any other check. Anthropic may add values.

      - `"ingest"`

      - `"maintenance"`

      - `"media_erasure"`

      - `"read"`

      - `"verify"`

  - `validated_at: string`

    When the status last became `active`, in RFC 3339 format.

    format: date-time

### Beta Google Managed Project Storage Region Failed

- `BetaGoogleManagedProjectStorageRegionFailed object`

  The region stopped retrying verification before the configured bucket passed. To restart verification, send the region a bucket again. It can be the same bucket.

  - `type: "failed"`

    default: failed

  - `effective_bucket: BetaGoogleManagedProjectEffectiveBucket or null`

    The bucket that the region applies now. While a replacement bucket is `pending` or `failed`, this is the previous bucket. `null` when the region applies no bucket.

    - `bucket_name: string`

      The bucket's Cloud Storage name.

    - `project_number: string`

      The number of the Google Cloud project that holds the bucket, in decimal.

  - `failed_checks: array of BetaGoogleManagedProjectStorageFailedCheck`

    The checks that the last reported verification attempt failed.

    - `check: "bucket_settings" or "deletion_policy" or "encryption" or 8 more`

      Which check failed, such as `label_mismatch` or `grant_mismatch`. Anthropic may add values.

      - `"bucket_settings"`

      - `"deletion_policy"`

      - `"encryption"`

      - `"grant_mismatch"`

      - `"kms_key_refused"`

      - `"label_mismatch"`

      - `"lifecycle_rules"`

      - `"location_mismatch"`

      - `"probe_failed"`

      - `"project_not_verified"`

      - `"versioning"`

    - `message: string`

      What failed and, where you can fix it, what to change.

    - `role: "ingest" or "maintenance" or "media_erasure" or 2 more or null`

      On a check about one of the accounts that Anthropic uses to reach the bucket, that account's kind of access, such as `ingest`. `null` on any other check. Anthropic may add values.

      - `"ingest"`

      - `"maintenance"`

      - `"media_erasure"`

      - `"read"`

      - `"verify"`

### Beta Google Managed Project Storage Region Not Configured

- `BetaGoogleManagedProjectStorageRegionNotConfigured object`

  No bucket is set for this region.

  - `type: "not_configured"`

    default: not_configured

  - `effective_bucket: BetaGoogleManagedProjectEffectiveBucket or null`

    The bucket that the region applies now. While a replacement bucket is `pending` or `failed`, this is the previous bucket. `null` when the region applies no bucket.

    - `bucket_name: string`

      The bucket's Cloud Storage name.

    - `project_number: string`

      The number of the Google Cloud project that holds the bucket, in decimal.

### Beta Google Managed Project Storage Region Pending

- `BetaGoogleManagedProjectStorageRegionPending object`

  The region is verifying the configured bucket.

  - `type: "pending"`

    default: pending

  - `effective_bucket: BetaGoogleManagedProjectEffectiveBucket or null`

    The bucket that the region applies now. While a replacement bucket is `pending` or `failed`, this is the previous bucket. `null` when the region applies no bucket.

    - `bucket_name: string`

      The bucket's Cloud Storage name.

    - `project_number: string`

      The number of the Google Cloud project that holds the bucket, in decimal.

  - `failed_checks: array of BetaGoogleManagedProjectStorageFailedCheck`

    The checks that the latest reported verification attempt failed. Empty when none has failed.

    - `check: "bucket_settings" or "deletion_policy" or "encryption" or 8 more`

      Which check failed, such as `label_mismatch` or `grant_mismatch`. Anthropic may add values.

      - `"bucket_settings"`

      - `"deletion_policy"`

      - `"encryption"`

      - `"grant_mismatch"`

      - `"kms_key_refused"`

      - `"label_mismatch"`

      - `"lifecycle_rules"`

      - `"location_mismatch"`

      - `"probe_failed"`

      - `"project_not_verified"`

      - `"versioning"`

    - `message: string`

      What failed and, where you can fix it, what to change.

    - `role: "ingest" or "maintenance" or "media_erasure" or 2 more or null`

      On a check about one of the accounts that Anthropic uses to reach the bucket, that account's kind of access, such as `ingest`. `null` on any other check. Anthropic may add values.

      - `"ingest"`

      - `"maintenance"`

      - `"media_erasure"`

      - `"read"`

      - `"verify"`

### Beta Google Managed Project Storage Region Status

- `BetaGoogleManagedProjectStorageRegionStatus = BetaGoogleManagedProjectStorageRegionNotConfigured or BetaGoogleManagedProjectStorageRegionPending or BetaGoogleManagedProjectStorageRegionActive or 2 more`

  - `BetaGoogleManagedProjectStorageRegionNotConfigured object`

    No bucket is set for this region.

    - `type: "not_configured"`

      default: not_configured

    - `effective_bucket: BetaGoogleManagedProjectEffectiveBucket or null`

      The bucket that the region applies now. While a replacement bucket is `pending` or `failed`, this is the previous bucket. `null` when the region applies no bucket.

      - `bucket_name: string`

        The bucket's Cloud Storage name.

      - `project_number: string`

        The number of the Google Cloud project that holds the bucket, in decimal.

  - `BetaGoogleManagedProjectStorageRegionPending object`

    The region is verifying the configured bucket.

    - `type: "pending"`

      default: pending

    - `effective_bucket: BetaGoogleManagedProjectEffectiveBucket or null`

      The bucket that the region applies now. While a replacement bucket is `pending` or `failed`, this is the previous bucket. `null` when the region applies no bucket.

    - `failed_checks: array of BetaGoogleManagedProjectStorageFailedCheck`

      The checks that the latest reported verification attempt failed. Empty when none has failed.

      - `check: "bucket_settings" or "deletion_policy" or "encryption" or 8 more`

        Which check failed, such as `label_mismatch` or `grant_mismatch`. Anthropic may add values.

        - `"bucket_settings"`

        - `"deletion_policy"`

        - `"encryption"`

        - `"grant_mismatch"`

        - `"kms_key_refused"`

        - `"label_mismatch"`

        - `"lifecycle_rules"`

        - `"location_mismatch"`

        - `"probe_failed"`

        - `"project_not_verified"`

        - `"versioning"`

      - `message: string`

        What failed and, where you can fix it, what to change.

      - `role: "ingest" or "maintenance" or "media_erasure" or 2 more or null`

        On a check about one of the accounts that Anthropic uses to reach the bucket, that account's kind of access, such as `ingest`. `null` on any other check. Anthropic may add values.

        - `"ingest"`

        - `"maintenance"`

        - `"media_erasure"`

        - `"read"`

        - `"verify"`

  - `BetaGoogleManagedProjectStorageRegionActive object`

    The configured bucket passed verification, and the region applies it.

    - `type: "active"`

      default: active

    - `effective_bucket: BetaGoogleManagedProjectEffectiveBucket or null`

      The bucket that the region applies now. While a replacement bucket is `pending` or `failed`, this is the previous bucket. `null` when the region applies no bucket.

    - `failed_checks: array of BetaGoogleManagedProjectStorageFailedCheck`

      The checks that the latest reported daily verification failed. Empty when it passed.

      - `check: "bucket_settings" or "deletion_policy" or "encryption" or 8 more`

        Which check failed, such as `label_mismatch` or `grant_mismatch`. Anthropic may add values.

      - `message: string`

        What failed and, where you can fix it, what to change.

      - `role: "ingest" or "maintenance" or "media_erasure" or 2 more or null`

        On a check about one of the accounts that Anthropic uses to reach the bucket, that account's kind of access, such as `ingest`. `null` on any other check. Anthropic may add values.

    - `validated_at: string`

      When the status last became `active`, in RFC 3339 format.

      format: date-time

  - `BetaGoogleManagedProjectStorageRegionFailed object`

    The region stopped retrying verification before the configured bucket passed. To restart verification, send the region a bucket again. It can be the same bucket.

    - `type: "failed"`

      default: failed

    - `effective_bucket: BetaGoogleManagedProjectEffectiveBucket or null`

      The bucket that the region applies now. While a replacement bucket is `pending` or `failed`, this is the previous bucket. `null` when the region applies no bucket.

    - `failed_checks: array of BetaGoogleManagedProjectStorageFailedCheck`

      The checks that the last reported verification attempt failed.

      - `check: "bucket_settings" or "deletion_policy" or "encryption" or 8 more`

        Which check failed, such as `label_mismatch` or `grant_mismatch`. Anthropic may add values.

      - `message: string`

        What failed and, where you can fix it, what to change.

      - `role: "ingest" or "maintenance" or "media_erasure" or 2 more or null`

        On a check about one of the accounts that Anthropic uses to reach the bucket, that account's kind of access, such as `ingest`. `null` on any other check. Anthropic may add values.

  - `BetaGoogleManagedProjectStorageRegionSuspended object`

    Anthropic has withdrawn or paused its approval of customer-owned storage for this project, so the region does not apply the control.

    - `type: "suspended"`

      default: suspended

    - `effective_bucket: BetaGoogleManagedProjectEffectiveBucket or null`

      The bucket that the region applies now. While a replacement bucket is `pending` or `failed`, this is the previous bucket. `null` when the region applies no bucket.

### Beta Google Managed Project Storage Region Suspended

- `BetaGoogleManagedProjectStorageRegionSuspended object`

  Anthropic has withdrawn or paused its approval of customer-owned storage for this project, so the region does not apply the control.

  - `type: "suspended"`

    default: suspended

  - `effective_bucket: BetaGoogleManagedProjectEffectiveBucket or null`

    The bucket that the region applies now. While a replacement bucket is `pending` or `failed`, this is the previous bucket. `null` when the region applies no bucket.

    - `bucket_name: string`

      The bucket's Cloud Storage name.

    - `project_number: string`

      The number of the Google Cloud project that holds the bucket, in decimal.