---
title: Delete a Credential
url: https://platform.claude.com/docs/en/api/beta/vaults/credentials/delete
---

# Delete a Credential

**DELETE** `/v1/vaults/{vault_id}/credentials/{credential_id}`

Delete a Credential

## Path parameters

- `vault_id: string`

  Identifier of the vault containing the credential.

- `credential_id: string`

  Unique identifier of the credential to delete.

## Headers

- `"anthropic-version": optional string`

  The version of the Claude API you want to use.

  Read more about versioning and our version history [here](https://platform.claude.com/docs/en/api/versioning?sdk=http).

- `"anthropic-beta": optional array of AnthropicBeta`

  This endpoint is in beta: requests must send `managed-agents-2026-04-01` in this header.

  - `string`

  - `"computer-use-2024-10-22"`

  - `"computer-use-2025-01-24"`

  - `"output-128k-2025-02-19"`

  - `"mcp-client-2025-04-04"`

  - `"mcp-client-2025-11-20"`

  - `"dev-full-thinking-2025-05-14"`

  - `"interleaved-thinking-2025-05-14"`

  - `"code-execution-2025-05-22"`

  - `"context-1m-2025-08-07"`

  - `"context-management-2025-06-27"`

  - `"model-context-window-exceeded-2025-08-26"`

  - `"fast-mode-2026-02-01"`

  - `"output-300k-2026-03-24"`

  - `"user-profiles-2026-03-24"`

  - `"user-profiles-2026-08-18"`

  - `"user-profiles-2026-09-04"`

  - `"advisor-tool-2026-03-01"`

  - `"managed-agents-2026-04-01"`

  - `"dreaming-2026-04-21"`

  - `"thinking-token-count-2026-05-13"`

  - `"server-side-fallback-2026-06-01"`

  - `"server-side-fallback-2026-07-01"`

  - `"fallback-credit-2026-06-01"`

  - `"fallback-credit-2026-07-01"`

  - `"agent-memory-2026-07-22"`

  - `"mid-conversation-tool-changes-2026-07-01"`

  - `"compact-2026-01-12"`

  - `"computer-use-2025-11-24"`

  - `"mcp-tunnels-2026-06-22"`

  - `"structured-outputs-2025-11-13"`

  - `"task-budgets-2026-03-13"`

  - `"thinking-display-updates-2026-08-18"`

  - `"mid-conversation-output-config-2026-07-01"`

  - `"thinking-binding-controls-2026-08-01"`

  - `"mid-conversation-system-clear-at-2026-08-21"`

  - `"compact-2026-09-04"`

  - `"inline-tools-2026-09-15"`

  - `"mcp-client-2026-09-15"`

  - `"ce-plugins-2026-09-01"`

  - `"spend-limit-reads-2026-09-26"`

  - `"telemetry-destinations-2026-08-11"`

  - `"webhooks-2026-10-07"`

  - `"admin-user-sign-out-2026-10-08"`

  - `"message-threads-2026-08-12"`

  - `"analytics-usage-cost-2026-08-24"`

  - `"experimental-claude-tag-2026-10-21"`

  - `"admin-ip-allowlist-2026-10-22"`

  - `"ce-claude-code-managed-settings-2026-10-06"`

  - `"ce-connectors-2026-09-16"`

  - `"ce-project-tags-2026-10-09"`

  - `"efs-2026-10-01"`

  - `"google-managed-data-controls-2026-09-01"`

  - `"mcp-client-2026-11-21"`

  - `"platform-efs-attestation-2026-11-05"`

  - `"resumption-2026-10-08"`

  - `"thinking-display-titles-2026-12-01"`

  - `"user-profiles-billing-2026-10-01"`

- `"anthropic-workspace-id": optional string`

  Optional header to select the Workspace for this request. The value is a Workspace ID (for example, `wrkspc_011CZkZaBF1tNoB5wlCeusgy`).

  Only needed for credentials that can act on more than one Workspace. A credential that belongs to a specific Workspace may omit it; if sent, it must match that Workspace.

## Returns

- `BetaManagedAgentsDeletedCredential object`

  Confirmation of a deleted credential.

  - `type: "vault_credential_deleted"`

  - `vault_credential_id: string`

    The unique ID of the deleted credential (`vcrd_...`).

  - `id: string`

    **Deprecated**: Use `vault_credential_id` instead; `id` always has the same value.

    The unique ID of the deleted credential (`vcrd_...`).

## Example

```bash
curl https://api.anthropic.com/v1/vaults/$VAULT_ID/credentials/$CREDENTIAL_ID \
    -X DELETE \
    -H 'anthropic-version: 2026-10-21' \
    -H 'anthropic-beta: managed-agents-2026-04-01' \
    -H "Authorization: Bearer $ANTHROPIC_API_KEY"
```

### Response (200)

```json
{
  "id": "vcrd_011CZkZEMt8gZan2iYPQfSkw",
  "type": "vault_credential_deleted",
  "vault_credential_id": "vcrd_011CZkZEMt8gZan2iYPQfSkw"
}
```

## Example (Claude Platform on AWS)

```bash
curl https://aws-external-anthropic.$AWS_REGION.api.aws/v1/vaults/$VAULT_ID/credentials/$CREDENTIAL_ID \
    -X DELETE \
    -H 'anthropic-version: 2026-10-21' \
    -H 'anthropic-beta: managed-agents-2026-04-01' \
    --aws-sigv4 "aws:amz:$AWS_REGION:aws-external-anthropic" \
    --user "$AWS_ACCESS_KEY_ID:$AWS_SECRET_ACCESS_KEY" \
    -H "x-amz-security-token: $AWS_SESSION_TOKEN" \
    -H "anthropic-workspace-id: $ANTHROPIC_AWS_WORKSPACE_ID"
```

## Example (Google Cloud, Anthropic managed)

```bash
curl https://claude.googleapis.com/v1/projects/$ANTHROPIC_GOOGLE_CLOUD_PROJECT/locations/global/workspaces/$ANTHROPIC_GOOGLE_CLOUD_WORKSPACE_ID/invoke/v1/vaults/$VAULT_ID/credentials/$CREDENTIAL_ID \
    -X DELETE \
    -H 'anthropic-version: 2026-10-21' \
    -H 'anthropic-beta: managed-agents-2026-04-01' \
    -H "Authorization: Bearer $(gcloud auth application-default print-access-token)"
```