---
title: Delete a Memory (Amazon Bedrock)
url: https://platform.claude.com/docs/en/api/beta/bedrock/memory_stores/memories/delete
---

# Delete a Memory (Amazon Bedrock)

**DELETE** `/anthropic/v1/memory_stores/{memory_store_id}/memories/{memory_id}`

Delete a Memory

## Path parameters

- `memory_store_id: string`

  The ID of the memory store that holds the memory (`memstore_...`).

- `memory_id: string`

  The ID of the memory to delete (`mem_...`).

## Query parameters

- `expected_content_sha256: optional string`

  Delete the memory only if its current `content_sha256` equals this value, given as 64 lowercase hexadecimal characters. Omit it to delete unconditionally. If the hashes differ, the request fails with HTTP status 409 and nothing is deleted.

## Headers

- `"anthropic-version": optional string`

  The version of the Claude API you want to use.

  Read more about versioning and our version history [here](https://platform.claude.com/docs/en/api/versioning?sdk=http).

- `"anthropic-beta": optional array of AnthropicBeta`

  This endpoint is in beta: requests must send `managed-agents-2026-04-01` in this header.

  - `string`

  - `"computer-use-2024-10-22"`

  - `"computer-use-2025-01-24"`

  - `"output-128k-2025-02-19"`

  - `"mcp-client-2025-04-04"`

  - `"mcp-client-2025-11-20"`

  - `"dev-full-thinking-2025-05-14"`

  - `"interleaved-thinking-2025-05-14"`

  - `"code-execution-2025-05-22"`

  - `"context-1m-2025-08-07"`

  - `"context-management-2025-06-27"`

  - `"model-context-window-exceeded-2025-08-26"`

  - `"fast-mode-2026-02-01"`

  - `"output-300k-2026-03-24"`

  - `"user-profiles-2026-03-24"`

  - `"user-profiles-2026-08-18"`

  - `"user-profiles-2026-09-04"`

  - `"advisor-tool-2026-03-01"`

  - `"managed-agents-2026-04-01"`

  - `"dreaming-2026-04-21"`

  - `"thinking-token-count-2026-05-13"`

  - `"server-side-fallback-2026-06-01"`

  - `"server-side-fallback-2026-07-01"`

  - `"fallback-credit-2026-06-01"`

  - `"fallback-credit-2026-07-01"`

  - `"agent-memory-2026-07-22"`

  - `"mid-conversation-tool-changes-2026-07-01"`

  - `"compact-2026-01-12"`

  - `"computer-use-2025-11-24"`

  - `"mcp-tunnels-2026-06-22"`

  - `"structured-outputs-2025-11-13"`

  - `"task-budgets-2026-03-13"`

  - `"thinking-display-updates-2026-08-18"`

  - `"mid-conversation-output-config-2026-07-01"`

  - `"thinking-binding-controls-2026-08-01"`

  - `"mid-conversation-system-clear-at-2026-08-21"`

  - `"compact-2026-09-04"`

  - `"inline-tools-2026-09-15"`

  - `"mcp-client-2026-09-15"`

  - `"ce-plugins-2026-09-01"`

  - `"spend-limit-reads-2026-09-26"`

  - `"telemetry-destinations-2026-08-11"`

  - `"webhooks-2026-10-07"`

  - `"admin-user-sign-out-2026-10-08"`

  - `"message-threads-2026-08-12"`

  - `"analytics-usage-cost-2026-08-24"`

  - `"experimental-claude-tag-2026-10-21"`

  - `"admin-ip-allowlist-2026-10-22"`

  - `"ce-claude-code-managed-settings-2026-10-06"`

  - `"ce-connectors-2026-09-16"`

  - `"ce-project-tags-2026-10-09"`

  - `"efs-2026-10-01"`

  - `"google-managed-data-controls-2026-09-01"`

  - `"mcp-client-2026-11-21"`

  - `"platform-efs-attestation-2026-11-05"`

  - `"resumption-2026-10-08"`

  - `"thinking-display-titles-2026-12-01"`

  - `"user-profiles-billing-2026-10-01"`

## Returns

- `BetaManagedAgentsDeletedMemory object`

  The confirmation that [Delete a Memory](https://platform.claude.com/docs/en/api/beta/memory_stores/memories/delete?sdk=http) returns.

  Deleting a memory doesn't delete its versions. [List Memory Versions](https://platform.claude.com/docs/en/api/beta/memory_stores/memory_versions/list?sdk=http) returns them while they are retained: each version is kept for at least the version retention period after it was written, unless the store itself is deleted.

  See the [memory guide](https://platform.claude.com/docs/en/managed-agents/memory?sdk=http#audit-memory-changes) to learn more about how long versions are kept.

  - `type: "memory_deleted"`

  - `memory_id: string`

    ID of the deleted memory (a `mem_...` value).

  - `id: string`

    **Deprecated**: Use `memory_id` instead.

    ID of the deleted memory (a `mem_...` value).

## Example

```bash
curl https://bedrock.$AWS_REGION.amazonaws.com/anthropic/v1/memory_stores/$MEMORY_STORE_ID/memories/$MEMORY_ID \
    -X DELETE \
    -H 'anthropic-version: 2026-10-21' \
    -H 'anthropic-beta: managed-agents-2026-04-01' \
    --aws-sigv4 "aws:amz:$AWS_REGION:bedrock" \
    --user "$AWS_ACCESS_KEY_ID:$AWS_SECRET_ACCESS_KEY" \
    -H "x-amz-security-token: $AWS_SESSION_TOKEN"
```

### Response (200)

```json
{
  "id": "id",
  "memory_id": "memory_id",
  "type": "memory_deleted"
}
```