---
title: Delete a Memory
url: https://platform.claude.com/docs/en/api/beta/memory_stores/memories/delete
---

# Delete a Memory

See the [Amazon Bedrock version](/docs/en/api/http/beta/bedrock/memory_stores/memories/delete.md) of this page.

**DELETE** `/v1/memory_stores/{memory_store_id}/memories/{memory_id}`

Delete a Memory

## Path parameters

- `memory_store_id: string`

  The ID of the memory store that holds the memory (`memstore_...`).

- `memory_id: string`

  The ID of the memory to delete (`mem_...`).

## Query parameters

- `expected_content_sha256: optional string`

  Delete the memory only if its current `content_sha256` equals this value, given as 64 lowercase hexadecimal characters. Omit it to delete unconditionally.

  If the hashes differ, the request fails with HTTP status 409 and nothing is deleted.

## Headers

- `"anthropic-version": optional string`

  The version of the Claude API you want to use.

  Read more about versioning and our version history [here](https://platform.claude.com/docs/en/api/versioning?sdk=http).

- `"anthropic-beta": optional array of AnthropicBeta`

  This endpoint is in beta: requests must send `agent-memory-2026-07-22` or `managed-agents-2026-04-01` in this header.

  - `string`

  - `"computer-use-2024-10-22"`

  - `"computer-use-2025-01-24"`

  - `"output-128k-2025-02-19"`

  - `"mcp-client-2025-04-04"`

  - `"mcp-client-2025-11-20"`

  - `"dev-full-thinking-2025-05-14"`

  - `"interleaved-thinking-2025-05-14"`

  - `"code-execution-2025-05-22"`

  - `"context-1m-2025-08-07"`

  - `"context-management-2025-06-27"`

  - `"model-context-window-exceeded-2025-08-26"`

  - `"fast-mode-2026-02-01"`

  - `"output-300k-2026-03-24"`

  - `"user-profiles-2026-03-24"`

  - `"user-profiles-2026-08-18"`

  - `"user-profiles-2026-09-04"`

  - `"advisor-tool-2026-03-01"`

  - `"managed-agents-2026-04-01"`

  - `"dreaming-2026-04-21"`

  - `"thinking-token-count-2026-05-13"`

  - `"server-side-fallback-2026-06-01"`

  - `"server-side-fallback-2026-07-01"`

  - `"fallback-credit-2026-06-01"`

  - `"fallback-credit-2026-07-01"`

  - `"agent-memory-2026-07-22"`

  - `"mid-conversation-tool-changes-2026-07-01"`

  - `"compact-2026-01-12"`

  - `"computer-use-2025-11-24"`

  - `"mcp-tunnels-2026-06-22"`

  - `"structured-outputs-2025-11-13"`

  - `"task-budgets-2026-03-13"`

  - `"thinking-display-updates-2026-08-18"`

  - `"mid-conversation-output-config-2026-07-01"`

  - `"thinking-binding-controls-2026-08-01"`

  - `"mid-conversation-system-clear-at-2026-08-21"`

  - `"compact-2026-09-04"`

  - `"inline-tools-2026-09-15"`

  - `"mcp-client-2026-09-15"`

  - `"ce-plugins-2026-09-01"`

  - `"spend-limit-reads-2026-09-26"`

  - `"telemetry-destinations-2026-08-11"`

  - `"webhooks-2026-10-07"`

  - `"admin-user-sign-out-2026-10-08"`

  - `"message-threads-2026-08-12"`

  - `"analytics-usage-cost-2026-08-24"`

  - `"experimental-claude-tag-2026-10-21"`

  - `"admin-ip-allowlist-2026-10-22"`

  - `"ce-claude-code-managed-settings-2026-10-06"`

  - `"ce-connectors-2026-09-16"`

  - `"ce-project-tags-2026-10-09"`

  - `"efs-2026-10-01"`

  - `"google-managed-data-controls-2026-09-01"`

  - `"mcp-client-2026-11-21"`

  - `"platform-efs-attestation-2026-11-05"`

  - `"resumption-2026-10-08"`

  - `"thinking-display-titles-2026-12-01"`

  - `"user-profiles-billing-2026-10-01"`

- `"anthropic-workspace-id": optional string`

  Optional header to select the Workspace for this request. The value is a Workspace ID (for example, `wrkspc_011CZkZaBF1tNoB5wlCeusgy`).

  Only needed for credentials that can act on more than one Workspace. A credential that belongs to a specific Workspace may omit it; if sent, it must match that Workspace.

## Returns

- `BetaManagedAgentsDeletedMemory object`

  The confirmation that [Delete a Memory](https://platform.claude.com/docs/en/api/beta/memory_stores/memories/delete?sdk=http) returns.

  Deleting a memory doesn't delete its versions. [List Memory Versions](https://platform.claude.com/docs/en/api/beta/memory_stores/memory_versions/list?sdk=http) returns them while they are retained: each version is kept for at least the version retention period after it was written, unless the store itself is deleted.

  See the [memory guide](https://platform.claude.com/docs/en/managed-agents/memory?sdk=http#audit-memory-changes) to learn more about how long versions are kept.

  - `type: "memory_deleted"`

  - `memory_id: string`

    ID of the deleted memory (a `mem_...` value).

  - `id: string`

    **Deprecated**: Use `memory_id` instead.

    ID of the deleted memory (a `mem_...` value).

## Example

```bash
curl https://api.anthropic.com/v1/memory_stores/$MEMORY_STORE_ID/memories/$MEMORY_ID \
    -X DELETE \
    -H 'anthropic-version: 2026-10-21' \
    -H 'anthropic-beta: agent-memory-2026-07-22' \
    -H "Authorization: Bearer $ANTHROPIC_API_KEY"
```

### Response (200)

```json
{
  "id": "id",
  "memory_id": "memory_id",
  "type": "memory_deleted"
}
```

## Example (Claude Platform on AWS)

```bash
curl https://aws-external-anthropic.$AWS_REGION.api.aws/v1/memory_stores/$MEMORY_STORE_ID/memories/$MEMORY_ID \
    -X DELETE \
    -H 'anthropic-version: 2026-10-21' \
    -H 'anthropic-beta: agent-memory-2026-07-22' \
    --aws-sigv4 "aws:amz:$AWS_REGION:aws-external-anthropic" \
    --user "$AWS_ACCESS_KEY_ID:$AWS_SECRET_ACCESS_KEY" \
    -H "x-amz-security-token: $AWS_SESSION_TOKEN" \
    -H "anthropic-workspace-id: $ANTHROPIC_AWS_WORKSPACE_ID"
```

## Example (Google Cloud, Anthropic managed)

```bash
curl https://claude.googleapis.com/v1/projects/$ANTHROPIC_GOOGLE_CLOUD_PROJECT/locations/global/workspaces/$ANTHROPIC_GOOGLE_CLOUD_WORKSPACE_ID/invoke/v1/memory_stores/$MEMORY_STORE_ID/memories/$MEMORY_ID \
    -X DELETE \
    -H 'anthropic-version: 2026-10-21' \
    -H 'anthropic-beta: agent-memory-2026-07-22' \
    -H "Authorization: Bearer $(gcloud auth application-default print-access-token)"
```