---
title: Delete a Memory Store (Amazon Bedrock)
url: https://platform.claude.com/docs/en/api/beta/bedrock/memory_stores/delete
---

# Delete a Memory Store (Amazon Bedrock)

**DELETE** `/anthropic/v1/memory_stores/{memory_store_id}`

Delete a Memory Store

## Path parameters

- `memory_store_id: string`

  The ID of the memory store to delete (`memstore_...`). Deleting a store can't be undone, and no other store can take its ID.

## Headers

- `"anthropic-version": optional string`

  The version of the Claude API you want to use.

  Read more about versioning and our version history [here](https://platform.claude.com/docs/en/api/versioning?sdk=http).

- `"anthropic-beta": optional array of AnthropicBeta`

  This endpoint is in beta: requests must send `managed-agents-2026-04-01` in this header.

  - `string`

  - `"computer-use-2024-10-22"`

  - `"computer-use-2025-01-24"`

  - `"output-128k-2025-02-19"`

  - `"mcp-client-2025-04-04"`

  - `"mcp-client-2025-11-20"`

  - `"dev-full-thinking-2025-05-14"`

  - `"interleaved-thinking-2025-05-14"`

  - `"code-execution-2025-05-22"`

  - `"context-1m-2025-08-07"`

  - `"context-management-2025-06-27"`

  - `"model-context-window-exceeded-2025-08-26"`

  - `"fast-mode-2026-02-01"`

  - `"output-300k-2026-03-24"`

  - `"user-profiles-2026-03-24"`

  - `"user-profiles-2026-08-18"`

  - `"user-profiles-2026-09-04"`

  - `"advisor-tool-2026-03-01"`

  - `"managed-agents-2026-04-01"`

  - `"dreaming-2026-04-21"`

  - `"thinking-token-count-2026-05-13"`

  - `"server-side-fallback-2026-06-01"`

  - `"server-side-fallback-2026-07-01"`

  - `"fallback-credit-2026-06-01"`

  - `"fallback-credit-2026-07-01"`

  - `"agent-memory-2026-07-22"`

  - `"mid-conversation-tool-changes-2026-07-01"`

  - `"compact-2026-01-12"`

  - `"computer-use-2025-11-24"`

  - `"mcp-tunnels-2026-06-22"`

  - `"structured-outputs-2025-11-13"`

  - `"task-budgets-2026-03-13"`

  - `"thinking-display-updates-2026-08-18"`

  - `"mid-conversation-output-config-2026-07-01"`

  - `"thinking-binding-controls-2026-08-01"`

  - `"mid-conversation-system-clear-at-2026-08-21"`

  - `"compact-2026-09-04"`

  - `"inline-tools-2026-09-15"`

  - `"mcp-client-2026-09-15"`

  - `"ce-plugins-2026-09-01"`

  - `"spend-limit-reads-2026-09-26"`

  - `"telemetry-destinations-2026-08-11"`

  - `"webhooks-2026-10-07"`

  - `"admin-user-sign-out-2026-10-08"`

  - `"message-threads-2026-08-12"`

  - `"analytics-usage-cost-2026-08-24"`

  - `"experimental-claude-tag-2026-10-21"`

  - `"admin-ip-allowlist-2026-10-22"`

  - `"ce-claude-code-managed-settings-2026-10-06"`

  - `"ce-connectors-2026-09-16"`

  - `"ce-project-tags-2026-10-09"`

  - `"efs-2026-10-01"`

  - `"google-managed-data-controls-2026-09-01"`

  - `"mcp-client-2026-11-21"`

  - `"platform-efs-attestation-2026-11-05"`

  - `"resumption-2026-10-08"`

  - `"thinking-display-titles-2026-12-01"`

  - `"user-profiles-billing-2026-10-01"`

## Returns

- `BetaManagedAgentsDeletedMemoryStore object`

  Confirmation that a `memory_store` was deleted.

  - `type: "memory_store_deleted"`

  - `memory_store_id: string`

    ID of the deleted memory store (a `memstore_...` identifier). The store and all its memories and versions are no longer retrievable.

  - `id: string`

    **Deprecated**: Use `memory_store_id` instead.

    ID of the deleted memory store (a `memstore_...` identifier). The store and all its memories and versions are no longer retrievable.

## Example

```bash
curl https://bedrock.$AWS_REGION.amazonaws.com/anthropic/v1/memory_stores/$MEMORY_STORE_ID \
    -X DELETE \
    -H 'anthropic-version: 2026-10-21' \
    -H 'anthropic-beta: managed-agents-2026-04-01' \
    --aws-sigv4 "aws:amz:$AWS_REGION:bedrock" \
    --user "$AWS_ACCESS_KEY_ID:$AWS_SECRET_ACCESS_KEY" \
    -H "x-amz-security-token: $AWS_SESSION_TOKEN"
```

### Response (200)

```json
{
  "id": "id",
  "memory_store_id": "memory_store_id",
  "type": "memory_store_deleted"
}
```