---
title: Delete a Memory Store
url: https://platform.claude.com/docs/en/api/beta/memory_stores/delete
---

# Delete a Memory Store

See the [Amazon Bedrock version](/docs/en/api/http/beta/bedrock/memory_stores/delete.md) of this page.

**DELETE** `/v1/memory_stores/{memory_store_id}`

Delete a Memory Store

## Path parameters

- `memory_store_id: string`

  The ID of the memory store to delete (`memstore_...`).

  Deleting a store also deletes all its memories and memory versions. It can't be undone.

## Headers

- `"anthropic-version": optional string`

  The version of the Claude API you want to use.

  Read more about versioning and our version history [here](https://platform.claude.com/docs/en/api/versioning?sdk=http).

- `"anthropic-beta": optional array of AnthropicBeta`

  This endpoint is in beta: requests must send `agent-memory-2026-07-22` or `managed-agents-2026-04-01` in this header.

  - `string`

  - `"computer-use-2024-10-22"`

  - `"computer-use-2025-01-24"`

  - `"output-128k-2025-02-19"`

  - `"mcp-client-2025-04-04"`

  - `"mcp-client-2025-11-20"`

  - `"dev-full-thinking-2025-05-14"`

  - `"interleaved-thinking-2025-05-14"`

  - `"code-execution-2025-05-22"`

  - `"context-1m-2025-08-07"`

  - `"context-management-2025-06-27"`

  - `"model-context-window-exceeded-2025-08-26"`

  - `"fast-mode-2026-02-01"`

  - `"output-300k-2026-03-24"`

  - `"user-profiles-2026-03-24"`

  - `"user-profiles-2026-08-18"`

  - `"user-profiles-2026-09-04"`

  - `"advisor-tool-2026-03-01"`

  - `"managed-agents-2026-04-01"`

  - `"dreaming-2026-04-21"`

  - `"thinking-token-count-2026-05-13"`

  - `"server-side-fallback-2026-06-01"`

  - `"server-side-fallback-2026-07-01"`

  - `"fallback-credit-2026-06-01"`

  - `"fallback-credit-2026-07-01"`

  - `"agent-memory-2026-07-22"`

  - `"mid-conversation-tool-changes-2026-07-01"`

  - `"compact-2026-01-12"`

  - `"computer-use-2025-11-24"`

  - `"mcp-tunnels-2026-06-22"`

  - `"structured-outputs-2025-11-13"`

  - `"task-budgets-2026-03-13"`

  - `"thinking-display-updates-2026-08-18"`

  - `"mid-conversation-output-config-2026-07-01"`

  - `"thinking-binding-controls-2026-08-01"`

  - `"mid-conversation-system-clear-at-2026-08-21"`

  - `"compact-2026-09-04"`

  - `"inline-tools-2026-09-15"`

  - `"mcp-client-2026-09-15"`

  - `"ce-plugins-2026-09-01"`

  - `"spend-limit-reads-2026-09-26"`

  - `"telemetry-destinations-2026-08-11"`

  - `"webhooks-2026-10-07"`

  - `"admin-user-sign-out-2026-10-08"`

  - `"message-threads-2026-08-12"`

  - `"analytics-usage-cost-2026-08-24"`

  - `"experimental-claude-tag-2026-10-21"`

  - `"admin-ip-allowlist-2026-10-22"`

  - `"ce-claude-code-managed-settings-2026-10-06"`

  - `"ce-connectors-2026-09-16"`

  - `"ce-project-tags-2026-10-09"`

  - `"efs-2026-10-01"`

  - `"google-managed-data-controls-2026-09-01"`

  - `"mcp-client-2026-11-21"`

  - `"platform-efs-attestation-2026-11-05"`

  - `"resumption-2026-10-08"`

  - `"thinking-display-titles-2026-12-01"`

  - `"user-profiles-billing-2026-10-01"`

- `"anthropic-workspace-id": optional string`

  Optional header to select the Workspace for this request. The value is a Workspace ID (for example, `wrkspc_011CZkZaBF1tNoB5wlCeusgy`).

  Only needed for credentials that can act on more than one Workspace. A credential that belongs to a specific Workspace may omit it; if sent, it must match that Workspace.

## Returns

- `BetaManagedAgentsDeletedMemoryStore object`

  Confirmation that a `memory_store` was deleted.

  - `type: "memory_store_deleted"`

  - `memory_store_id: string`

    ID of the deleted memory store (a `memstore_...` identifier). The store and all its memories and versions are no longer retrievable.

  - `id: string`

    **Deprecated**: Use `memory_store_id` instead.

    ID of the deleted memory store (a `memstore_...` identifier). The store and all its memories and versions are no longer retrievable.

## Example

```bash
curl https://api.anthropic.com/v1/memory_stores/$MEMORY_STORE_ID \
    -X DELETE \
    -H 'anthropic-version: 2026-10-21' \
    -H 'anthropic-beta: agent-memory-2026-07-22' \
    -H "Authorization: Bearer $ANTHROPIC_API_KEY"
```

### Response (200)

```json
{
  "id": "id",
  "memory_store_id": "memory_store_id",
  "type": "memory_store_deleted"
}
```

## Example (Claude Platform on AWS)

```bash
curl https://aws-external-anthropic.$AWS_REGION.api.aws/v1/memory_stores/$MEMORY_STORE_ID \
    -X DELETE \
    -H 'anthropic-version: 2026-10-21' \
    -H 'anthropic-beta: agent-memory-2026-07-22' \
    --aws-sigv4 "aws:amz:$AWS_REGION:aws-external-anthropic" \
    --user "$AWS_ACCESS_KEY_ID:$AWS_SECRET_ACCESS_KEY" \
    -H "x-amz-security-token: $AWS_SESSION_TOKEN" \
    -H "anthropic-workspace-id: $ANTHROPIC_AWS_WORKSPACE_ID"
```

## Example (Google Cloud, Anthropic managed)

```bash
curl https://claude.googleapis.com/v1/projects/$ANTHROPIC_GOOGLE_CLOUD_PROJECT/locations/global/workspaces/$ANTHROPIC_GOOGLE_CLOUD_WORKSPACE_ID/invoke/v1/memory_stores/$MEMORY_STORE_ID \
    -X DELETE \
    -H 'anthropic-version: 2026-10-21' \
    -H 'anthropic-beta: agent-memory-2026-07-22' \
    -H "Authorization: Bearer $(gcloud auth application-default print-access-token)"
```