---
title: Delete a Message Batch
url: https://platform.claude.com/docs/en/api/beta/messages/batches/delete
---

# Delete a Message Batch

**DELETE** `/v1/messages/batches/{message_batch_id}`

Delete a Message Batch.

Message Batches can only be deleted once they've finished processing. If you'd like to delete an in-progress batch, you must first cancel it.

Learn more about the Message Batches API in our [user guide](https://platform.claude.com/docs/en/build-with-claude/batch-processing?sdk=http)

## Path parameters

- `message_batch_id: string`

  ID of the Message Batch.

## Headers

- `"anthropic-version": optional string`

  The version of the Claude API you want to use.

  Read more about versioning and our version history [here](https://platform.claude.com/docs/en/api/versioning?sdk=http).

- `"anthropic-beta": optional array of AnthropicBeta`

  Optional header to specify the beta version(s) you want to use.

  - `string`

  - `"computer-use-2024-10-22"`

  - `"computer-use-2025-01-24"`

  - `"output-128k-2025-02-19"`

  - `"mcp-client-2025-04-04"`

  - `"mcp-client-2025-11-20"`

  - `"dev-full-thinking-2025-05-14"`

  - `"interleaved-thinking-2025-05-14"`

  - `"code-execution-2025-05-22"`

  - `"context-1m-2025-08-07"`

  - `"context-management-2025-06-27"`

  - `"model-context-window-exceeded-2025-08-26"`

  - `"fast-mode-2026-02-01"`

  - `"output-300k-2026-03-24"`

  - `"user-profiles-2026-03-24"`

  - `"user-profiles-2026-08-18"`

  - `"user-profiles-2026-09-04"`

  - `"advisor-tool-2026-03-01"`

  - `"managed-agents-2026-04-01"`

  - `"dreaming-2026-04-21"`

  - `"thinking-token-count-2026-05-13"`

  - `"server-side-fallback-2026-06-01"`

  - `"server-side-fallback-2026-07-01"`

  - `"fallback-credit-2026-06-01"`

  - `"fallback-credit-2026-07-01"`

  - `"agent-memory-2026-07-22"`

  - `"mid-conversation-tool-changes-2026-07-01"`

  - `"compact-2026-01-12"`

  - `"computer-use-2025-11-24"`

  - `"mcp-tunnels-2026-06-22"`

  - `"structured-outputs-2025-11-13"`

  - `"task-budgets-2026-03-13"`

  - `"thinking-display-updates-2026-08-18"`

  - `"mid-conversation-output-config-2026-07-01"`

  - `"thinking-binding-controls-2026-08-01"`

  - `"mid-conversation-system-clear-at-2026-08-21"`

  - `"compact-2026-09-04"`

  - `"inline-tools-2026-09-15"`

  - `"mcp-client-2026-09-15"`

  - `"ce-plugins-2026-09-01"`

  - `"spend-limit-reads-2026-09-26"`

  - `"telemetry-destinations-2026-08-11"`

  - `"webhooks-2026-10-07"`

  - `"admin-user-sign-out-2026-10-08"`

  - `"message-threads-2026-08-12"`

  - `"analytics-usage-cost-2026-08-24"`

  - `"experimental-claude-tag-2026-10-21"`

  - `"admin-ip-allowlist-2026-10-22"`

  - `"ce-claude-code-managed-settings-2026-10-06"`

  - `"ce-connectors-2026-09-16"`

  - `"ce-project-tags-2026-10-09"`

  - `"efs-2026-10-01"`

  - `"google-managed-data-controls-2026-09-01"`

  - `"mcp-client-2026-11-21"`

  - `"platform-efs-attestation-2026-11-05"`

  - `"resumption-2026-10-08"`

  - `"thinking-display-titles-2026-12-01"`

  - `"user-profiles-billing-2026-10-01"`

- `"anthropic-workspace-id": optional string`

  Optional header to select the Workspace for this request. The value is a Workspace ID (for example, `wrkspc_011CZkZaBF1tNoB5wlCeusgy`).

  Only needed for credentials that can act on more than one Workspace. A credential that belongs to a specific Workspace may omit it; if sent, it must match that Workspace.

## Returns

- `BetaDeletedMessageBatch object`

  - `type: "message_batch_deleted"`

    Deleted object type.

    For Message Batches, this is always `"message_batch_deleted"`.

    default: message_batch_deleted

  - `message_batch_id: string`

    ID of the Message Batch.

  - `id: string`

    **Deprecated**: Use `message_batch_id` instead; `id` always has the same value.

    ID of the Message Batch.

## Errors

Any method can also return the general [HTTP errors](https://platform.claude.com/docs/en/api/errors?sdk=http).

Each code below is the value of `error.details.error_code` in the response body.

- `claude_code_key_creator_not_member` (HTTP status 400)

  The API key belongs to the Claude Code workspace, and the user who created it is no longer a member of the organization or of that workspace.

- `organization_on_hold` (HTTP status 400)

  Anthropic has disabled the organization for trust and safety reasons. An organization disabled for any other reason, such as billing, does not get this code. `appeal_url`, when present, is where the organization can appeal.

## Example

```bash
curl https://api.anthropic.com/v1/messages/batches/$MESSAGE_BATCH_ID \
    -X DELETE \
    -H 'anthropic-version: 2026-10-21' \
    -H "Authorization: Bearer $ANTHROPIC_API_KEY"
```

### Response (200)

```json
{
  "id": "msgbatch_013Zva2CMHLNnXjNJJKqJ2EF",
  "message_batch_id": "msgbatch_013Zva2CMHLNnXjNJJKqJ2EF",
  "type": "message_batch_deleted"
}
```

## Example (Claude Platform on AWS)

```bash
curl https://aws-external-anthropic.$AWS_REGION.api.aws/v1/messages/batches/$MESSAGE_BATCH_ID \
    -X DELETE \
    -H 'anthropic-version: 2026-10-21' \
    --aws-sigv4 "aws:amz:$AWS_REGION:aws-external-anthropic" \
    --user "$AWS_ACCESS_KEY_ID:$AWS_SECRET_ACCESS_KEY" \
    -H "x-amz-security-token: $AWS_SESSION_TOKEN" \
    -H "anthropic-workspace-id: $ANTHROPIC_AWS_WORKSPACE_ID"
```

## Example (Google Cloud, Anthropic managed)

```bash
curl https://claude.googleapis.com/v1/projects/$ANTHROPIC_GOOGLE_CLOUD_PROJECT/locations/global/workspaces/$ANTHROPIC_GOOGLE_CLOUD_WORKSPACE_ID/invoke/v1/messages/batches/$MESSAGE_BATCH_ID \
    -X DELETE \
    -H 'anthropic-version: 2026-10-21' \
    -H "Authorization: Bearer $(gcloud auth application-default print-access-token)"
```