---
title: Delete a Telemetry Destination
url: https://platform.claude.com/docs/en/api/beta/organization/telemetry_destinations/delete
---

# Delete a Telemetry Destination

**DELETE** `/v1/organizations/telemetry_destinations/{destination_id}`

Delete a destination and its workspace list.

The API stops sending spans to the destination. The spans of the workspaces it covered still go to the other destinations that cover them. A deleted destination can't be read, listed, or restored.

See the [OpenTelemetry export guide](https://platform.claude.com/docs/en/manage-claude/opentelemetry/api?sdk=http#delivery-and-health) to learn more about managing a destination.

## Path parameters

- `destination_id: string`

  ID of the destination (`tdst_...`).

## Headers

- `"anthropic-version": optional string`

  The version of the Claude API you want to use.

  Read more about versioning and our version history [here](https://platform.claude.com/docs/en/api/versioning?sdk=http).

- `"anthropic-beta": optional array of AnthropicBeta`

  Optional header to specify the beta version(s) you want to use.

  - `string`

  - `"computer-use-2024-10-22"`

  - `"computer-use-2025-01-24"`

  - `"output-128k-2025-02-19"`

  - `"mcp-client-2025-04-04"`

  - `"mcp-client-2025-11-20"`

  - `"dev-full-thinking-2025-05-14"`

  - `"interleaved-thinking-2025-05-14"`

  - `"code-execution-2025-05-22"`

  - `"context-1m-2025-08-07"`

  - `"context-management-2025-06-27"`

  - `"model-context-window-exceeded-2025-08-26"`

  - `"fast-mode-2026-02-01"`

  - `"output-300k-2026-03-24"`

  - `"user-profiles-2026-03-24"`

  - `"user-profiles-2026-08-18"`

  - `"user-profiles-2026-09-04"`

  - `"advisor-tool-2026-03-01"`

  - `"managed-agents-2026-04-01"`

  - `"dreaming-2026-04-21"`

  - `"thinking-token-count-2026-05-13"`

  - `"server-side-fallback-2026-06-01"`

  - `"server-side-fallback-2026-07-01"`

  - `"fallback-credit-2026-06-01"`

  - `"fallback-credit-2026-07-01"`

  - `"agent-memory-2026-07-22"`

  - `"mid-conversation-tool-changes-2026-07-01"`

  - `"compact-2026-01-12"`

  - `"computer-use-2025-11-24"`

  - `"mcp-tunnels-2026-06-22"`

  - `"structured-outputs-2025-11-13"`

  - `"task-budgets-2026-03-13"`

  - `"thinking-display-updates-2026-08-18"`

  - `"mid-conversation-output-config-2026-07-01"`

  - `"thinking-binding-controls-2026-08-01"`

  - `"mid-conversation-system-clear-at-2026-08-21"`

  - `"compact-2026-09-04"`

  - `"inline-tools-2026-09-15"`

  - `"mcp-client-2026-09-15"`

  - `"ce-plugins-2026-09-01"`

  - `"spend-limit-reads-2026-09-26"`

  - `"telemetry-destinations-2026-08-11"`

  - `"webhooks-2026-10-07"`

  - `"admin-user-sign-out-2026-10-08"`

  - `"message-threads-2026-08-12"`

  - `"analytics-usage-cost-2026-08-24"`

  - `"experimental-claude-tag-2026-10-21"`

  - `"admin-ip-allowlist-2026-10-22"`

  - `"ce-claude-code-managed-settings-2026-10-06"`

  - `"ce-connectors-2026-09-16"`

  - `"ce-project-tags-2026-10-09"`

  - `"efs-2026-10-01"`

  - `"google-managed-data-controls-2026-09-01"`

  - `"mcp-client-2026-11-21"`

  - `"platform-efs-attestation-2026-11-05"`

  - `"resumption-2026-10-08"`

  - `"thinking-display-titles-2026-12-01"`

  - `"user-profiles-billing-2026-10-01"`

## Returns

- `BetaDeletedTelemetryDestination object`

  Confirmation that a destination was deleted.

  - `type: "telemetry_destination_deleted"`

  - `telemetry_destination_id: string`

    ID of the deleted destination (`tdst_...`).

## Example

```bash
curl https://api.anthropic.com/v1/organizations/telemetry_destinations/$DESTINATION_ID \
    -X DELETE \
    -H 'anthropic-version: 2026-10-21' \
    -H "Authorization: Bearer $ANTHROPIC_API_KEY"
```

### Response (200)

```json
{
  "telemetry_destination_id": "telemetry_destination_id",
  "type": "telemetry_destination_deleted"
}
```

## Example (Claude Platform on AWS)

```bash
curl https://aws-external-anthropic.$AWS_REGION.api.aws/v1/organizations/telemetry_destinations/$DESTINATION_ID \
    -X DELETE \
    -H 'anthropic-version: 2026-10-21' \
    --aws-sigv4 "aws:amz:$AWS_REGION:aws-external-anthropic" \
    --user "$AWS_ACCESS_KEY_ID:$AWS_SECRET_ACCESS_KEY" \
    -H "x-amz-security-token: $AWS_SESSION_TOKEN" \
    -H "anthropic-workspace-id: $ANTHROPIC_AWS_WORKSPACE_ID"
```

## Example (Google Cloud, Anthropic managed)

```bash
curl https://claude.googleapis.com/v1/projects/$ANTHROPIC_GOOGLE_CLOUD_PROJECT/locations/global/claudeOrganization/invoke/v1/organizations/telemetry_destinations/$DESTINATION_ID \
    -X DELETE \
    -H 'anthropic-version: 2026-10-21' \
    -H "Authorization: Bearer $(gcloud auth application-default print-access-token)"
```