---
title: Delete a Vault
url: https://platform.claude.com/docs/en/api/beta/vaults/delete
---

# Delete a Vault

**DELETE** `/v1/vaults/{vault_id}`

Delete a Vault

## Path parameters

- `vault_id: string`

  Unique identifier of the vault to delete.

## Headers

- `"anthropic-version": optional string`

  The version of the Claude API you want to use.

  Read more about versioning and our version history [here](https://platform.claude.com/docs/en/api/versioning?sdk=http).

- `"anthropic-beta": optional array of AnthropicBeta`

  This endpoint is in beta: requests must send `managed-agents-2026-04-01` in this header.

  - `string`

  - `"computer-use-2024-10-22"`

  - `"computer-use-2025-01-24"`

  - `"output-128k-2025-02-19"`

  - `"mcp-client-2025-04-04"`

  - `"mcp-client-2025-11-20"`

  - `"dev-full-thinking-2025-05-14"`

  - `"interleaved-thinking-2025-05-14"`

  - `"code-execution-2025-05-22"`

  - `"context-1m-2025-08-07"`

  - `"context-management-2025-06-27"`

  - `"model-context-window-exceeded-2025-08-26"`

  - `"fast-mode-2026-02-01"`

  - `"output-300k-2026-03-24"`

  - `"user-profiles-2026-03-24"`

  - `"user-profiles-2026-08-18"`

  - `"user-profiles-2026-09-04"`

  - `"advisor-tool-2026-03-01"`

  - `"managed-agents-2026-04-01"`

  - `"dreaming-2026-04-21"`

  - `"thinking-token-count-2026-05-13"`

  - `"server-side-fallback-2026-06-01"`

  - `"server-side-fallback-2026-07-01"`

  - `"fallback-credit-2026-06-01"`

  - `"fallback-credit-2026-07-01"`

  - `"agent-memory-2026-07-22"`

  - `"mid-conversation-tool-changes-2026-07-01"`

  - `"compact-2026-01-12"`

  - `"computer-use-2025-11-24"`

  - `"mcp-tunnels-2026-06-22"`

  - `"structured-outputs-2025-11-13"`

  - `"task-budgets-2026-03-13"`

  - `"thinking-display-updates-2026-08-18"`

  - `"mid-conversation-output-config-2026-07-01"`

  - `"thinking-binding-controls-2026-08-01"`

  - `"mid-conversation-system-clear-at-2026-08-21"`

  - `"compact-2026-09-04"`

  - `"inline-tools-2026-09-15"`

  - `"mcp-client-2026-09-15"`

  - `"ce-plugins-2026-09-01"`

  - `"spend-limit-reads-2026-09-26"`

  - `"telemetry-destinations-2026-08-11"`

  - `"webhooks-2026-10-07"`

  - `"admin-user-sign-out-2026-10-08"`

  - `"message-threads-2026-08-12"`

  - `"analytics-usage-cost-2026-08-24"`

  - `"experimental-claude-tag-2026-10-21"`

  - `"admin-ip-allowlist-2026-10-22"`

  - `"ce-claude-code-managed-settings-2026-10-06"`

  - `"ce-connectors-2026-09-16"`

  - `"ce-project-tags-2026-10-09"`

  - `"efs-2026-10-01"`

  - `"google-managed-data-controls-2026-09-01"`

  - `"mcp-client-2026-11-21"`

  - `"platform-efs-attestation-2026-11-05"`

  - `"resumption-2026-10-08"`

  - `"thinking-display-titles-2026-12-01"`

  - `"user-profiles-billing-2026-10-01"`

- `"anthropic-workspace-id": optional string`

  Optional header to select the Workspace for this request. The value is a Workspace ID (for example, `wrkspc_011CZkZaBF1tNoB5wlCeusgy`).

  Only needed for credentials that can act on more than one Workspace. A credential that belongs to a specific Workspace may omit it; if sent, it must match that Workspace.

## Returns

- `BetaManagedAgentsDeletedVault object`

  Confirmation of a deleted vault.

  - `type: "vault_deleted"`

  - `vault_id: string`

    The unique ID of the deleted vault (`vlt_...`).

  - `id: string`

    **Deprecated**: Use `vault_id` instead; `id` always has the same value.

    The unique ID of the deleted vault (`vlt_...`).

## Example

```bash
curl https://api.anthropic.com/v1/vaults/$VAULT_ID \
    -X DELETE \
    -H 'anthropic-version: 2026-10-21' \
    -H 'anthropic-beta: managed-agents-2026-04-01' \
    -H "Authorization: Bearer $ANTHROPIC_API_KEY"
```

### Response (200)

```json
{
  "id": "vlt_011CZkZDLs7fYzm1hXNPeRjv",
  "type": "vault_deleted",
  "vault_id": "vlt_011CZkZDLs7fYzm1hXNPeRjv"
}
```

## Example (Claude Platform on AWS)

```bash
curl https://aws-external-anthropic.$AWS_REGION.api.aws/v1/vaults/$VAULT_ID \
    -X DELETE \
    -H 'anthropic-version: 2026-10-21' \
    -H 'anthropic-beta: managed-agents-2026-04-01' \
    --aws-sigv4 "aws:amz:$AWS_REGION:aws-external-anthropic" \
    --user "$AWS_ACCESS_KEY_ID:$AWS_SECRET_ACCESS_KEY" \
    -H "x-amz-security-token: $AWS_SESSION_TOKEN" \
    -H "anthropic-workspace-id: $ANTHROPIC_AWS_WORKSPACE_ID"
```

## Example (Google Cloud, Anthropic managed)

```bash
curl https://claude.googleapis.com/v1/projects/$ANTHROPIC_GOOGLE_CLOUD_PROJECT/locations/global/workspaces/$ANTHROPIC_GOOGLE_CLOUD_WORKSPACE_ID/invoke/v1/vaults/$VAULT_ID \
    -X DELETE \
    -H 'anthropic-version: 2026-10-21' \
    -H 'anthropic-beta: managed-agents-2026-04-01' \
    -H "Authorization: Bearer $(gcloud auth application-default print-access-token)"
```