---
title: Delete Bundle Credential
url: https://platform.claude.com/docs/en/api/beta/organization/claude_tag/bundles/credentials/delete
---

# Delete Bundle Credential

**DELETE** `/v1/organizations/claude_tag/bundles/{bundle_id}/credentials/{credential_id}`

Delete a credential and the access to hosts that it gave. Claude Tag stops sending it within about a minute. This does not revoke the secret at the service. You cannot undo a deletion.

## Path parameters

- `bundle_id: string`

  The Bundle's identifier, starting with `capp_`.

- `credential_id: string`

  The credential's identifier, starting with `apc_`.

## Headers

- `"anthropic-version": optional string`

  The version of the Claude API you want to use.

  Read more about versioning and our version history [here](https://platform.claude.com/docs/en/api/versioning?sdk=http).

- `"anthropic-beta": optional array of AnthropicBeta`

  This endpoint is in beta: requests must send `experimental-claude-tag-2026-10-21` in this header.

  - `string`

  - `"computer-use-2024-10-22"`

  - `"computer-use-2025-01-24"`

  - `"output-128k-2025-02-19"`

  - `"mcp-client-2025-04-04"`

  - `"mcp-client-2025-11-20"`

  - `"dev-full-thinking-2025-05-14"`

  - `"interleaved-thinking-2025-05-14"`

  - `"code-execution-2025-05-22"`

  - `"context-1m-2025-08-07"`

  - `"context-management-2025-06-27"`

  - `"model-context-window-exceeded-2025-08-26"`

  - `"fast-mode-2026-02-01"`

  - `"output-300k-2026-03-24"`

  - `"user-profiles-2026-03-24"`

  - `"user-profiles-2026-08-18"`

  - `"user-profiles-2026-09-04"`

  - `"advisor-tool-2026-03-01"`

  - `"managed-agents-2026-04-01"`

  - `"dreaming-2026-04-21"`

  - `"thinking-token-count-2026-05-13"`

  - `"server-side-fallback-2026-06-01"`

  - `"server-side-fallback-2026-07-01"`

  - `"fallback-credit-2026-06-01"`

  - `"fallback-credit-2026-07-01"`

  - `"agent-memory-2026-07-22"`

  - `"mid-conversation-tool-changes-2026-07-01"`

  - `"compact-2026-01-12"`

  - `"computer-use-2025-11-24"`

  - `"mcp-tunnels-2026-06-22"`

  - `"structured-outputs-2025-11-13"`

  - `"task-budgets-2026-03-13"`

  - `"thinking-display-updates-2026-08-18"`

  - `"mid-conversation-output-config-2026-07-01"`

  - `"thinking-binding-controls-2026-08-01"`

  - `"mid-conversation-system-clear-at-2026-08-21"`

  - `"compact-2026-09-04"`

  - `"inline-tools-2026-09-15"`

  - `"mcp-client-2026-09-15"`

  - `"ce-plugins-2026-09-01"`

  - `"spend-limit-reads-2026-09-26"`

  - `"telemetry-destinations-2026-08-11"`

  - `"webhooks-2026-10-07"`

  - `"admin-user-sign-out-2026-10-08"`

  - `"message-threads-2026-08-12"`

  - `"analytics-usage-cost-2026-08-24"`

  - `"experimental-claude-tag-2026-10-21"`

  - `"admin-ip-allowlist-2026-10-22"`

  - `"ce-claude-code-managed-settings-2026-10-06"`

  - `"ce-connectors-2026-09-16"`

  - `"ce-project-tags-2026-10-09"`

  - `"efs-2026-10-01"`

  - `"google-managed-data-controls-2026-09-01"`

  - `"mcp-client-2026-11-21"`

  - `"platform-efs-attestation-2026-11-05"`

  - `"resumption-2026-10-08"`

  - `"thinking-display-titles-2026-12-01"`

  - `"user-profiles-billing-2026-10-01"`

## Returns

- `BetaClaudeTagDeletedBundleCredential object`

  Confirms that a credential was deleted.

  - `type: "bundle_credential_deleted"`

  - `bundle_credential_id: string`

    The identifier the credential had.

## Errors

Any method can also return the general [HTTP errors](https://platform.claude.com/docs/en/api/errors?sdk=http).

Each code below is the value of `error.details.error_code` in the response body.

- `bundle_attachment_not_supported` (HTTP status 400)

  The Bundle has an attachment this API does not support editing, so the Bundle can be changed only in claude.ai.

- `bundle_on_call` (HTTP status 400)

  This Bundle is managed in claude.ai and can't be changed through the API.

- `credential_read_only` (HTTP status 400)

  The credential is read-only: it is changed in claude.ai.

- `api_key_scope_missing` (HTTP status 403)

  The API key lacks the scope the request needs: `read:claude_tag` for a read, `write:claude_tag` for a change.

- `claude_tag_credentials_not_enabled` (HTTP status 403)

  Bundle Credentials are not enabled for the organization. An organization owner can delete the credential in claude.ai.

- `claude_tag_writes_not_enabled` (HTTP status 403)

  Changes through the Claude Tag API are not enabled for the organization.

- `compliance_configuration_restricted` (HTTP status 403)

  The organization's compliance configuration does not let Claude Tag store anything new.

- `organization_level_scoped_api_key_required` (HTTP status 403)

  The credential is not a scoped API key that is bound at the organization level.

- `slack_channel_set_up_settings_conflict` (HTTP status 409)

  The request set the channel up, and something else then changed the channel or removed it. Nothing of `settings` was stored.

## Example

```bash
curl https://api.anthropic.com/v1/organizations/claude_tag/bundles/$BUNDLE_ID/credentials/$CREDENTIAL_ID \
    -X DELETE \
    -H 'anthropic-version: 2026-10-21' \
    -H 'anthropic-beta: experimental-claude-tag-2026-10-21' \
    -H "Authorization: Bearer $ANTHROPIC_API_KEY"
```

### Response (200)

```json
{
  "bundle_credential_id": "bundle_credential_id",
  "type": "bundle_credential_deleted"
}
```