---
title: Delete Bundle Domain
url: https://platform.claude.com/docs/en/api/beta/organization/claude_tag/bundles/domains/delete
---

# Delete Bundle Domain

**DELETE** `/v1/organizations/claude_tag/bundles/{bundle_id}/domains/{domain_id}`

Delete a Bundle Domain. Requests that it allowed or blocked are then decided by what else covers them.

## Path parameters

- `bundle_id: string`

  The Bundle's identifier, starting with `capp_`.

- `domain_id: string`

  The Bundle Domain's identifier, starting with `apr_`.

## Headers

- `"anthropic-version": optional string`

  The version of the Claude API you want to use.

  Read more about versioning and our version history [here](https://platform.claude.com/docs/en/api/versioning?sdk=http).

- `"anthropic-beta": optional array of AnthropicBeta`

  This endpoint is in beta: requests must send `experimental-claude-tag-2026-10-21` in this header.

  - `string`

  - `"computer-use-2024-10-22"`

  - `"computer-use-2025-01-24"`

  - `"output-128k-2025-02-19"`

  - `"mcp-client-2025-04-04"`

  - `"mcp-client-2025-11-20"`

  - `"dev-full-thinking-2025-05-14"`

  - `"interleaved-thinking-2025-05-14"`

  - `"code-execution-2025-05-22"`

  - `"context-1m-2025-08-07"`

  - `"context-management-2025-06-27"`

  - `"model-context-window-exceeded-2025-08-26"`

  - `"fast-mode-2026-02-01"`

  - `"output-300k-2026-03-24"`

  - `"user-profiles-2026-03-24"`

  - `"user-profiles-2026-08-18"`

  - `"user-profiles-2026-09-04"`

  - `"advisor-tool-2026-03-01"`

  - `"managed-agents-2026-04-01"`

  - `"dreaming-2026-04-21"`

  - `"thinking-token-count-2026-05-13"`

  - `"server-side-fallback-2026-06-01"`

  - `"server-side-fallback-2026-07-01"`

  - `"fallback-credit-2026-06-01"`

  - `"fallback-credit-2026-07-01"`

  - `"agent-memory-2026-07-22"`

  - `"mid-conversation-tool-changes-2026-07-01"`

  - `"compact-2026-01-12"`

  - `"computer-use-2025-11-24"`

  - `"mcp-tunnels-2026-06-22"`

  - `"structured-outputs-2025-11-13"`

  - `"task-budgets-2026-03-13"`

  - `"thinking-display-updates-2026-08-18"`

  - `"mid-conversation-output-config-2026-07-01"`

  - `"thinking-binding-controls-2026-08-01"`

  - `"mid-conversation-system-clear-at-2026-08-21"`

  - `"compact-2026-09-04"`

  - `"inline-tools-2026-09-15"`

  - `"mcp-client-2026-09-15"`

  - `"ce-plugins-2026-09-01"`

  - `"spend-limit-reads-2026-09-26"`

  - `"telemetry-destinations-2026-08-11"`

  - `"webhooks-2026-10-07"`

  - `"admin-user-sign-out-2026-10-08"`

  - `"message-threads-2026-08-12"`

  - `"analytics-usage-cost-2026-08-24"`

  - `"experimental-claude-tag-2026-10-21"`

  - `"admin-ip-allowlist-2026-10-22"`

  - `"ce-claude-code-managed-settings-2026-10-06"`

  - `"ce-connectors-2026-09-16"`

  - `"ce-project-tags-2026-10-09"`

  - `"efs-2026-10-01"`

  - `"google-managed-data-controls-2026-09-01"`

  - `"mcp-client-2026-11-21"`

  - `"platform-efs-attestation-2026-11-05"`

  - `"resumption-2026-10-08"`

  - `"thinking-display-titles-2026-12-01"`

  - `"user-profiles-billing-2026-10-01"`

## Returns

- `BetaClaudeTagDeletedBundleDomain object`

  Confirms that a Bundle Domain was deleted.

  - `type: "bundle_domain_deleted"`

  - `bundle_domain_id: string`

    The identifier the Bundle Domain had.

## Errors

Any method can also return the general [HTTP errors](https://platform.claude.com/docs/en/api/errors?sdk=http).

Each code below is the value of `error.details.error_code` in the response body.

- `bundle_attachment_not_supported` (HTTP status 400)

  The Bundle has an attachment this API does not support editing, so the Bundle can be changed only in claude.ai.

- `bundle_on_call` (HTTP status 400)

  This Bundle is managed in claude.ai and can't be changed through the API.

- `domain_read_only` (HTTP status 400)

  The Bundle Domain is read-only.

- `api_key_scope_missing` (HTTP status 403)

  The API key lacks the scope the request needs: `read:claude_tag` for a read, `write:claude_tag` for a change.

- `claude_tag_writes_not_enabled` (HTTP status 403)

  Changes through the Claude Tag API are not enabled for the organization.

- `compliance_configuration_restricted` (HTTP status 403)

  The organization's compliance configuration does not let Claude Tag store anything new.

- `organization_level_scoped_api_key_required` (HTTP status 403)

  The credential is not a scoped API key that is bound at the organization level.

- `slack_channel_set_up_settings_conflict` (HTTP status 409)

  The request set the channel up, and something else then changed the channel or removed it. Nothing of `settings` was stored.

## Example

```bash
curl https://api.anthropic.com/v1/organizations/claude_tag/bundles/$BUNDLE_ID/domains/$DOMAIN_ID \
    -X DELETE \
    -H 'anthropic-version: 2026-10-21' \
    -H 'anthropic-beta: experimental-claude-tag-2026-10-21' \
    -H "Authorization: Bearer $ANTHROPIC_API_KEY"
```

### Response (200)

```json
{
  "bundle_domain_id": "bundle_domain_id",
  "type": "bundle_domain_deleted"
}
```