---
title: Delete Connector Request Block
url: https://platform.claude.com/docs/en/api/beta/organization/connector_request_blocks/delete
---

# Delete Connector Request Block

**DELETE** `/v1/organizations/connector_request_blocks/{directory_connector_id}`

Remove the organization's Connector Request Block for one directory connector, so that
members can ask for the connector again.

Nothing else changes: members waiting on the connector keep waiting, and the connector
is not enabled. Returns `404` when the connector is not blocked, including when its
block was already removed.

**Accepted credentials:** an Admin API key with the `write:connector_requests` scope.

Every request must include the beta header `anthropic-beta: ce-connectors-2026-09-16`. A request without it returns `404`, exactly as if the endpoint did not exist. The Connectors API is in beta and is available to Claude Enterprise organizations only. It is not available to Claude Platform (Claude Console) organizations, or to organizations with HIPAA readiness enabled.

## Path parameters

- `directory_connector_id: string`

  ID of the connector's listing in the connector directory (prefixed `mcpd_`), the same ID as `directory_connector.id` on Connector Requests and Connector Request Blocks.

## Headers

- `"anthropic-beta": array of AnthropicBeta`

  This endpoint is in beta: requests must send `ce-connectors-2026-09-16` in this header.

  - `string`

  - `"computer-use-2024-10-22"`

  - `"computer-use-2025-01-24"`

  - `"output-128k-2025-02-19"`

  - `"mcp-client-2025-04-04"`

  - `"mcp-client-2025-11-20"`

  - `"dev-full-thinking-2025-05-14"`

  - `"interleaved-thinking-2025-05-14"`

  - `"code-execution-2025-05-22"`

  - `"context-1m-2025-08-07"`

  - `"context-management-2025-06-27"`

  - `"model-context-window-exceeded-2025-08-26"`

  - `"fast-mode-2026-02-01"`

  - `"output-300k-2026-03-24"`

  - `"user-profiles-2026-03-24"`

  - `"user-profiles-2026-08-18"`

  - `"user-profiles-2026-09-04"`

  - `"advisor-tool-2026-03-01"`

  - `"managed-agents-2026-04-01"`

  - `"dreaming-2026-04-21"`

  - `"thinking-token-count-2026-05-13"`

  - `"server-side-fallback-2026-06-01"`

  - `"server-side-fallback-2026-07-01"`

  - `"fallback-credit-2026-06-01"`

  - `"fallback-credit-2026-07-01"`

  - `"agent-memory-2026-07-22"`

  - `"mid-conversation-tool-changes-2026-07-01"`

  - `"compact-2026-01-12"`

  - `"computer-use-2025-11-24"`

  - `"mcp-tunnels-2026-06-22"`

  - `"structured-outputs-2025-11-13"`

  - `"task-budgets-2026-03-13"`

  - `"thinking-display-updates-2026-08-18"`

  - `"mid-conversation-output-config-2026-07-01"`

  - `"thinking-binding-controls-2026-08-01"`

  - `"mid-conversation-system-clear-at-2026-08-21"`

  - `"compact-2026-09-04"`

  - `"inline-tools-2026-09-15"`

  - `"mcp-client-2026-09-15"`

  - `"ce-plugins-2026-09-01"`

  - `"spend-limit-reads-2026-09-26"`

  - `"telemetry-destinations-2026-08-11"`

  - `"webhooks-2026-10-07"`

  - `"admin-user-sign-out-2026-10-08"`

  - `"message-threads-2026-08-12"`

  - `"analytics-usage-cost-2026-08-24"`

  - `"experimental-claude-tag-2026-10-21"`

  - `"admin-ip-allowlist-2026-10-22"`

  - `"ce-claude-code-managed-settings-2026-10-06"`

  - `"ce-connectors-2026-09-16"`

  - `"ce-project-tags-2026-10-09"`

  - `"efs-2026-10-01"`

  - `"google-managed-data-controls-2026-09-01"`

  - `"mcp-client-2026-11-21"`

  - `"platform-efs-attestation-2026-11-05"`

  - `"resumption-2026-10-08"`

  - `"thinking-display-titles-2026-12-01"`

  - `"user-profiles-billing-2026-10-01"`

## Returns

- `BetaDeletedConnectorRequestBlock object`

  - `type: "connector_request_block_deleted"`

    Object type. Always `connector_request_block_deleted`.

    default: connector_request_block_deleted

  - `directory_connector_id: string`

    The directory connector whose block was removed (prefixed `mcpd_`).

## Errors

Any method can also return the general [HTTP errors](https://platform.claude.com/docs/en/api/errors?sdk=http).

Each code below is the value of `error.details.error_code` in the response body.

- `sandbox_egress_restricted` (HTTP status 403)

  The request came from a Claude sandbox with restricted network access, which is not allowed to make this request. Send it from outside the sandbox, or from a sandbox with unrestricted network access.

## Example

```bash
curl https://api.anthropic.com/v1/organizations/connector_request_blocks/$DIRECTORY_CONNECTOR_ID \
    -X DELETE \
    -H 'anthropic-version: 2026-10-21' \
    -H 'anthropic-beta: ce-connectors-2026-09-16' \
    -H "Authorization: Bearer $ANTHROPIC_API_KEY"
```

### Response (200)

```json
{
  "directory_connector_id": "directory_connector_id",
  "type": "connector_request_block_deleted"
}
```