---
title: Delete Environment
url: https://platform.claude.com/docs/en/api/beta/environments/delete
---

# Delete Environment

**DELETE** `/v1/environments/{environment_id}`

Delete an environment by ID. Returns a confirmation of the deletion.

## Path parameters

- `environment_id: string`

## Headers

- `"anthropic-version": optional string`

  The version of the Claude API you want to use.

  Read more about versioning and our version history [here](https://platform.claude.com/docs/en/api/versioning?sdk=http).

- `"anthropic-beta": optional array of AnthropicBeta`

  Optional header to specify the beta version(s) you want to use.

  - `string`

  - `"computer-use-2024-10-22"`

  - `"computer-use-2025-01-24"`

  - `"output-128k-2025-02-19"`

  - `"mcp-client-2025-04-04"`

  - `"mcp-client-2025-11-20"`

  - `"dev-full-thinking-2025-05-14"`

  - `"interleaved-thinking-2025-05-14"`

  - `"code-execution-2025-05-22"`

  - `"context-1m-2025-08-07"`

  - `"context-management-2025-06-27"`

  - `"model-context-window-exceeded-2025-08-26"`

  - `"fast-mode-2026-02-01"`

  - `"output-300k-2026-03-24"`

  - `"user-profiles-2026-03-24"`

  - `"user-profiles-2026-08-18"`

  - `"user-profiles-2026-09-04"`

  - `"advisor-tool-2026-03-01"`

  - `"managed-agents-2026-04-01"`

  - `"dreaming-2026-04-21"`

  - `"thinking-token-count-2026-05-13"`

  - `"server-side-fallback-2026-06-01"`

  - `"server-side-fallback-2026-07-01"`

  - `"fallback-credit-2026-06-01"`

  - `"fallback-credit-2026-07-01"`

  - `"agent-memory-2026-07-22"`

  - `"mid-conversation-tool-changes-2026-07-01"`

  - `"compact-2026-01-12"`

  - `"computer-use-2025-11-24"`

  - `"mcp-tunnels-2026-06-22"`

  - `"structured-outputs-2025-11-13"`

  - `"task-budgets-2026-03-13"`

  - `"thinking-display-updates-2026-08-18"`

  - `"mid-conversation-output-config-2026-07-01"`

  - `"thinking-binding-controls-2026-08-01"`

  - `"mid-conversation-system-clear-at-2026-08-21"`

  - `"compact-2026-09-04"`

  - `"inline-tools-2026-09-15"`

  - `"mcp-client-2026-09-15"`

  - `"ce-plugins-2026-09-01"`

  - `"spend-limit-reads-2026-09-26"`

  - `"telemetry-destinations-2026-08-11"`

  - `"webhooks-2026-10-07"`

  - `"admin-user-sign-out-2026-10-08"`

  - `"message-threads-2026-08-12"`

  - `"analytics-usage-cost-2026-08-24"`

  - `"experimental-claude-tag-2026-10-21"`

  - `"admin-ip-allowlist-2026-10-22"`

  - `"ce-claude-code-managed-settings-2026-10-06"`

  - `"ce-connectors-2026-09-16"`

  - `"ce-project-tags-2026-10-09"`

  - `"efs-2026-10-01"`

  - `"google-managed-data-controls-2026-09-01"`

  - `"mcp-client-2026-11-21"`

  - `"platform-efs-attestation-2026-11-05"`

  - `"resumption-2026-10-08"`

  - `"thinking-display-titles-2026-12-01"`

  - `"user-profiles-billing-2026-10-01"`

- `"anthropic-workspace-id": optional string`

  Optional header to select the Workspace for this request. The value is a Workspace ID (for example, `wrkspc_011CZkZaBF1tNoB5wlCeusgy`).

  Only needed for credentials that can act on more than one Workspace. A credential that belongs to a specific Workspace may omit it; if sent, it must match that Workspace.

## Returns

- `BetaEnvironmentDeleteResponse object`

  Response after deleting an environment.

  - `type: "environment_deleted"`

    The type of response

    default: environment_deleted

  - `environment_id: string`

    Environment identifier

  - `id: string`

    **Deprecated**: Use `environment_id` instead; `id` always has the same value.

    Environment identifier

## Errors

Any method can also return the general [HTTP errors](https://platform.claude.com/docs/en/api/errors?sdk=http).

Each code below is the value of `error.details.error_code` in the response body.

- `claude_code_key_creator_not_member` (HTTP status 400)

  The API key belongs to the Claude Code workspace, and the user who created it is no longer a member of the organization or of that workspace.

- `organization_on_hold` (HTTP status 400)

  Anthropic has disabled the organization for trust and safety reasons. An organization disabled for any other reason, such as billing, does not get this code. `appeal_url`, when present, is where the organization can appeal.

## Example

```bash
curl https://api.anthropic.com/v1/environments/$ENVIRONMENT_ID \
    -X DELETE \
    -H 'anthropic-version: 2026-10-21' \
    -H 'anthropic-beta: managed-agents-2026-04-01' \
    -H "Authorization: Bearer $ANTHROPIC_API_KEY"
```

### Response (200)

```json
{
  "id": "env_011CZkZ9X2dpNyB7HsEFoRfW",
  "environment_id": "env_011CZkZ9X2dpNyB7HsEFoRfW",
  "type": "environment_deleted"
}
```

## Example (Claude Platform on AWS)

```bash
curl https://aws-external-anthropic.$AWS_REGION.api.aws/v1/environments/$ENVIRONMENT_ID \
    -X DELETE \
    -H 'anthropic-version: 2026-10-21' \
    -H 'anthropic-beta: managed-agents-2026-04-01' \
    --aws-sigv4 "aws:amz:$AWS_REGION:aws-external-anthropic" \
    --user "$AWS_ACCESS_KEY_ID:$AWS_SECRET_ACCESS_KEY" \
    -H "x-amz-security-token: $AWS_SESSION_TOKEN" \
    -H "anthropic-workspace-id: $ANTHROPIC_AWS_WORKSPACE_ID"
```

## Example (Google Cloud, Anthropic managed)

```bash
curl https://claude.googleapis.com/v1/projects/$ANTHROPIC_GOOGLE_CLOUD_PROJECT/locations/global/workspaces/$ANTHROPIC_GOOGLE_CLOUD_WORKSPACE_ID/invoke/v1/environments/$ENVIRONMENT_ID \
    -X DELETE \
    -H 'anthropic-version: 2026-10-21' \
    -H 'anthropic-beta: managed-agents-2026-04-01' \
    -H "Authorization: Bearer $(gcloud auth application-default print-access-token)"
```