---
title: Delete External Key
url: https://platform.claude.com/docs/en/api/beta/organization/external_keys/delete
---

# Delete External Key

**DELETE** `/v1/organizations/external_keys/{external_key_id}`

Delete an external key config.

The request is rejected if any workspace still references this config.

## Path parameters

- `external_key_id: string`

  ID of the External Key.

  maxLength: 2048

## Headers

- `"anthropic-version": optional string`

  The version of the Claude API you want to use.

  Read more about versioning and our version history [here](https://platform.claude.com/docs/en/api/versioning?sdk=http).

## Returns

- `type: "external_key_deleted"`

  default: external_key_deleted

- `external_key_id: string`

  ID of the deleted External Key.

- `id: string`

  **Deprecated**: Use `external_key_id` instead; `id` always has the same value.

  ID of the deleted External Key.

## Errors

Any method can also return the general [HTTP errors](https://platform.claude.com/docs/en/api/errors?sdk=http).

Each code below is the value of `error.details.error_code` in the response body.

- `external_key_in_workspace_policy` (HTTP status 400)

  The External Key can't be deleted or reconfigured while the organization's Workspace Policy lists it as an allowed key.

- `sandbox_egress_restricted` (HTTP status 403)

  The request came from a Claude sandbox with restricted network access, which is not allowed to make this request. Send it from outside the sandbox, or from a sandbox with unrestricted network access.

## Example

```bash
curl https://api.anthropic.com/v1/organizations/external_keys/$EXTERNAL_KEY_ID \
    -X DELETE \
    -H 'anthropic-version: 2026-10-21' \
    -H "Authorization: Bearer $ANTHROPIC_API_KEY"
```

### Response (200)

```json
{
  "id": "ekey_01AbCdEfGhIjKlMnOpQrStUv",
  "external_key_id": "ekey_01AbCdEfGhIjKlMnOpQrStUv",
  "type": "external_key_deleted"
}
```

## Example (Claude Platform on AWS)

```bash
curl https://aws-external-anthropic.$AWS_REGION.api.aws/v1/organizations/external_keys/$EXTERNAL_KEY_ID \
    -X DELETE \
    -H 'anthropic-version: 2026-10-21' \
    --aws-sigv4 "aws:amz:$AWS_REGION:aws-external-anthropic" \
    --user "$AWS_ACCESS_KEY_ID:$AWS_SECRET_ACCESS_KEY" \
    -H "x-amz-security-token: $AWS_SESSION_TOKEN" \
    -H "anthropic-workspace-id: $ANTHROPIC_AWS_WORKSPACE_ID"
```

## Example (Google Cloud, Anthropic managed)

```bash
curl https://claude.googleapis.com/v1/projects/$ANTHROPIC_GOOGLE_CLOUD_PROJECT/locations/global/claudeOrganization/invoke/v1/organizations/external_keys/$EXTERNAL_KEY_ID \
    -X DELETE \
    -H 'anthropic-version: 2026-10-21' \
    -H "Authorization: Bearer $(gcloud auth application-default print-access-token)"
```