---
title: Delete External Storage
url: https://platform.claude.com/docs/en/api/beta/organization/external_storage/delete
---

# Delete External Storage

**DELETE** `/v1/organizations/external_storage/{external_storage_id}`

Delete External Storage. Storage that is pending configuration, available, or active
but never attached is deleted at once, unless an Enterprise Frontier Safeguards workspace
policy lists it. Other storage gets a 400 that says what to do next. On `draining`
storage that 400 can mean this delete started a removal that can't be undone. To check,
get the storage: if `status.removal_started` is true, delete it again later to finish.

## Path parameters

- `external_storage_id: string`

  The External Storage ID, which starts with `estrg_`. Through Claude Platform on AWS, storage whose `provider_config.type` is `aws` has its bucket ARN as its ID instead: `arn:<partition>:s3:::<bucket_name>`, where `<partition>` is the partition of the bucket's region.

## Headers

- `"anthropic-version": optional string`

  The version of the Claude API you want to use.

  Read more about versioning and our version history [here](https://platform.claude.com/docs/en/api/versioning?sdk=http).

- `"anthropic-beta": array of AnthropicBeta`

  This endpoint is in beta: requests must send `efs-2026-10-01` in this header.

  - `string`

  - `"computer-use-2024-10-22"`

  - `"computer-use-2025-01-24"`

  - `"output-128k-2025-02-19"`

  - `"mcp-client-2025-04-04"`

  - `"mcp-client-2025-11-20"`

  - `"dev-full-thinking-2025-05-14"`

  - `"interleaved-thinking-2025-05-14"`

  - `"code-execution-2025-05-22"`

  - `"context-1m-2025-08-07"`

  - `"context-management-2025-06-27"`

  - `"model-context-window-exceeded-2025-08-26"`

  - `"fast-mode-2026-02-01"`

  - `"output-300k-2026-03-24"`

  - `"user-profiles-2026-03-24"`

  - `"user-profiles-2026-08-18"`

  - `"user-profiles-2026-09-04"`

  - `"advisor-tool-2026-03-01"`

  - `"managed-agents-2026-04-01"`

  - `"dreaming-2026-04-21"`

  - `"thinking-token-count-2026-05-13"`

  - `"server-side-fallback-2026-06-01"`

  - `"server-side-fallback-2026-07-01"`

  - `"fallback-credit-2026-06-01"`

  - `"fallback-credit-2026-07-01"`

  - `"agent-memory-2026-07-22"`

  - `"mid-conversation-tool-changes-2026-07-01"`

  - `"compact-2026-01-12"`

  - `"computer-use-2025-11-24"`

  - `"mcp-tunnels-2026-06-22"`

  - `"structured-outputs-2025-11-13"`

  - `"task-budgets-2026-03-13"`

  - `"thinking-display-updates-2026-08-18"`

  - `"mid-conversation-output-config-2026-07-01"`

  - `"thinking-binding-controls-2026-08-01"`

  - `"mid-conversation-system-clear-at-2026-08-21"`

  - `"compact-2026-09-04"`

  - `"inline-tools-2026-09-15"`

  - `"mcp-client-2026-09-15"`

  - `"ce-plugins-2026-09-01"`

  - `"spend-limit-reads-2026-09-26"`

  - `"telemetry-destinations-2026-08-11"`

  - `"webhooks-2026-10-07"`

  - `"admin-user-sign-out-2026-10-08"`

  - `"message-threads-2026-08-12"`

  - `"analytics-usage-cost-2026-08-24"`

  - `"experimental-claude-tag-2026-10-21"`

  - `"admin-ip-allowlist-2026-10-22"`

  - `"ce-claude-code-managed-settings-2026-10-06"`

  - `"ce-connectors-2026-09-16"`

  - `"ce-project-tags-2026-10-09"`

  - `"efs-2026-10-01"`

  - `"google-managed-data-controls-2026-09-01"`

  - `"mcp-client-2026-11-21"`

  - `"platform-efs-attestation-2026-11-05"`

  - `"resumption-2026-10-08"`

  - `"thinking-display-titles-2026-12-01"`

  - `"user-profiles-billing-2026-10-01"`

## Returns

- `BetaDeletedExternalStorage object`

  - `type: "external_storage_deleted"`

    default: external_storage_deleted

  - `external_storage_id: string`

    The External Storage ID, which starts with `estrg_`. Through Claude Platform on AWS, storage whose `provider_config.type` is `aws` has its bucket ARN as its ID instead: `arn:<partition>:s3:::<bucket_name>`, where `<partition>` is the partition of the bucket's region.

  - `id: string`

    **Deprecated**: Use `external_storage_id` instead; `id` always has the same value.

    The External Storage ID, which starts with `estrg_`. Through Claude Platform on AWS, storage whose `provider_config.type` is `aws` has its bucket ARN as its ID instead: `arn:<partition>:s3:::<bucket_name>`, where `<partition>` is the partition of the bucket's region.

## Errors

Any method can also return the general [HTTP errors](https://platform.claude.com/docs/en/api/errors?sdk=http).

Each code below is the value of `error.details.error_code` in the response body.

- `external_storage_in_use` (HTTP status 400)

  The External Storage is `active` or `draining`, so this delete didn't erase it. The message says what to do next. On `draining` storage this delete may have started a removal that can't be undone: get the storage and read `status.removal_started`.

- `external_storage_in_workspace_policy` (HTTP status 400)

  The External Storage can't be deleted while an Enterprise Frontier Safeguards workspace policy lists it as allowed storage.

- `invalid_storage_arn` (HTTP status 400)

  On Claude Platform on AWS, the External Storage ID in the request is neither a bucket ARN nor an `estrg_` ID, or is the `estrg_` ID of AWS storage. Name AWS storage by its bucket ARN, `arn:<partition>:s3:::<bucket_name>`, which responses return as its `id`.

- `sandbox_egress_restricted` (HTTP status 403)

  The request came from a Claude sandbox with restricted network access, which is not allowed to make this request. Send it from outside the sandbox, or from a sandbox with unrestricted network access.

## Example

```bash
curl https://api.anthropic.com/v1/organizations/external_storage/$EXTERNAL_STORAGE_ID \
    -X DELETE \
    -H 'anthropic-version: 2026-10-21' \
    -H 'anthropic-beta: efs-2026-10-01' \
    -H "Authorization: Bearer $ANTHROPIC_API_KEY"
```

### Response (200)

```json
{
  "id": "estrg_01SDCCSbTxrXDpWc1phhtcfK",
  "external_storage_id": "estrg_01SDCCSbTxrXDpWc1phhtcfK",
  "type": "external_storage_deleted"
}
```

## Example (Claude Platform on AWS)

```bash
curl https://aws-external-anthropic.$AWS_REGION.api.aws/v1/organizations/external_storage/$EXTERNAL_STORAGE_ID \
    -X DELETE \
    -H 'anthropic-version: 2026-10-21' \
    -H 'anthropic-beta: efs-2026-10-01' \
    --aws-sigv4 "aws:amz:$AWS_REGION:aws-external-anthropic" \
    --user "$AWS_ACCESS_KEY_ID:$AWS_SECRET_ACCESS_KEY" \
    -H "x-amz-security-token: $AWS_SESSION_TOKEN" \
    -H "anthropic-workspace-id: $ANTHROPIC_AWS_WORKSPACE_ID"
```