---
title: Delete File
url: https://platform.claude.com/docs/en/api/beta/files/delete
---

# Delete File

**DELETE** `/v1/files/{file_id}`

Delete File

## Path parameters

- `file_id: string`

  ID of the File.

## Headers

- `"anthropic-version": optional string`

  The version of the Claude API you want to use.

  Read more about versioning and our version history [here](https://platform.claude.com/docs/en/api/versioning?sdk=http).

- `"anthropic-beta": optional array of AnthropicBeta`

  Optional header to specify the beta version(s) you want to use.

  - `string`

  - `"computer-use-2024-10-22"`

  - `"computer-use-2025-01-24"`

  - `"output-128k-2025-02-19"`

  - `"mcp-client-2025-04-04"`

  - `"mcp-client-2025-11-20"`

  - `"dev-full-thinking-2025-05-14"`

  - `"interleaved-thinking-2025-05-14"`

  - `"code-execution-2025-05-22"`

  - `"context-1m-2025-08-07"`

  - `"context-management-2025-06-27"`

  - `"model-context-window-exceeded-2025-08-26"`

  - `"fast-mode-2026-02-01"`

  - `"output-300k-2026-03-24"`

  - `"user-profiles-2026-03-24"`

  - `"user-profiles-2026-08-18"`

  - `"user-profiles-2026-09-04"`

  - `"advisor-tool-2026-03-01"`

  - `"managed-agents-2026-04-01"`

  - `"dreaming-2026-04-21"`

  - `"thinking-token-count-2026-05-13"`

  - `"server-side-fallback-2026-06-01"`

  - `"server-side-fallback-2026-07-01"`

  - `"fallback-credit-2026-06-01"`

  - `"fallback-credit-2026-07-01"`

  - `"agent-memory-2026-07-22"`

  - `"mid-conversation-tool-changes-2026-07-01"`

  - `"compact-2026-01-12"`

  - `"computer-use-2025-11-24"`

  - `"mcp-tunnels-2026-06-22"`

  - `"structured-outputs-2025-11-13"`

  - `"task-budgets-2026-03-13"`

  - `"thinking-display-updates-2026-08-18"`

  - `"mid-conversation-output-config-2026-07-01"`

  - `"thinking-binding-controls-2026-08-01"`

  - `"mid-conversation-system-clear-at-2026-08-21"`

  - `"compact-2026-09-04"`

  - `"inline-tools-2026-09-15"`

  - `"mcp-client-2026-09-15"`

  - `"ce-plugins-2026-09-01"`

  - `"spend-limit-reads-2026-09-26"`

  - `"telemetry-destinations-2026-08-11"`

  - `"webhooks-2026-10-07"`

  - `"admin-user-sign-out-2026-10-08"`

  - `"message-threads-2026-08-12"`

  - `"analytics-usage-cost-2026-08-24"`

  - `"experimental-claude-tag-2026-10-21"`

  - `"admin-ip-allowlist-2026-10-22"`

  - `"ce-claude-code-managed-settings-2026-10-06"`

  - `"ce-connectors-2026-09-16"`

  - `"ce-project-tags-2026-10-09"`

  - `"efs-2026-10-01"`

  - `"google-managed-data-controls-2026-09-01"`

  - `"mcp-client-2026-11-21"`

  - `"platform-efs-attestation-2026-11-05"`

  - `"resumption-2026-10-08"`

  - `"thinking-display-titles-2026-12-01"`

  - `"user-profiles-billing-2026-10-01"`

- `"anthropic-workspace-id": optional string`

  Optional header to select the Workspace for this request. The value is a Workspace ID (for example, `wrkspc_011CZkZaBF1tNoB5wlCeusgy`).

  Only needed for credentials that can act on more than one Workspace. A credential that belongs to a specific Workspace may omit it; if sent, it must match that Workspace.

## Returns

- `BetaDeletedFile object`

  - `type: optional "file_deleted"`

    Deleted object type.

    For file deletion, this is always `"file_deleted"`.

    default: file_deleted

  - `id: string`

    ID of the deleted file.

## Errors

Any method can also return the general [HTTP errors](https://platform.claude.com/docs/en/api/errors?sdk=http).

Each code below is the value of `error.details.error_code` in the response body.

- `claude_code_key_creator_not_member` (HTTP status 400)

  The API key belongs to the Claude Code workspace, and the user who created it is no longer a member of the organization or of that workspace.

- `cmek_key_disabled` (HTTP status 400)

  The workspace's customer-managed encryption key is disabled or revoked. Re-enable the key, then retry.

- `cmek_key_network_blocked` (HTTP status 400)

  The key management service's network access controls blocked the request to the workspace's customer-managed encryption key. The key itself may be healthy.

- `organization_on_hold` (HTTP status 400)

  Anthropic has disabled the organization for trust and safety reasons. An organization disabled for any other reason, such as billing, does not get this code. `appeal_url`, when present, is where the organization can appeal.

## Example

```bash
curl https://api.anthropic.com/v1/files/$FILE_ID \
    -X DELETE \
    -H 'anthropic-version: 2026-10-21' \
    -H "Authorization: Bearer $ANTHROPIC_API_KEY"
```

### Response (200)

```json
{
  "id": "file_011CNha8iCJcU1wXNR6q4V8w",
  "type": "file_deleted"
}
```

## Example (Claude Platform on AWS)

```bash
curl https://aws-external-anthropic.$AWS_REGION.api.aws/v1/files/$FILE_ID \
    -X DELETE \
    -H 'anthropic-version: 2026-10-21' \
    --aws-sigv4 "aws:amz:$AWS_REGION:aws-external-anthropic" \
    --user "$AWS_ACCESS_KEY_ID:$AWS_SECRET_ACCESS_KEY" \
    -H "x-amz-security-token: $AWS_SESSION_TOKEN" \
    -H "anthropic-workspace-id: $ANTHROPIC_AWS_WORKSPACE_ID"
```

## Example (Google Cloud, Anthropic managed)

```bash
curl https://claude.googleapis.com/v1/projects/$ANTHROPIC_GOOGLE_CLOUD_PROJECT/locations/global/workspaces/$ANTHROPIC_GOOGLE_CLOUD_WORKSPACE_ID/invoke/v1/files/$FILE_ID \
    -X DELETE \
    -H 'anthropic-version: 2026-10-21' \
    -H "Authorization: Bearer $(gcloud auth application-default print-access-token)"
```

## Example (Microsoft Foundry)

```bash
curl https://$ANTHROPIC_FOUNDRY_RESOURCE.services.ai.azure.com/anthropic/v1/files/$FILE_ID \
    -X DELETE \
    -H 'anthropic-version: 2026-10-21' \
    -H "api-key: $ANTHROPIC_FOUNDRY_API_KEY"
```