---
title: Delete Invite
url: https://platform.claude.com/docs/en/api/beta/organization/invites/delete
---

# Delete Invite

**DELETE** `/v1/organizations/invites/{invite_id}`

Delete a pending invite.

## Path parameters

- `invite_id: string`

  ID of the Invite.

## Headers

- `"anthropic-version": optional string`

  The version of the Claude API you want to use.

  Read more about versioning and our version history [here](https://platform.claude.com/docs/en/api/versioning?sdk=http).

## Returns

- `type: "invite_deleted"`

  Deleted object type.

  For Invites, this is always `"invite_deleted"`.

  default: invite_deleted

- `invite_id: string`

  ID of the Invite.

- `id: string`

  **Deprecated**: Use `invite_id` instead; `id` always has the same value.

  ID of the Invite.

## Errors

Any method can also return the general [HTTP errors](https://platform.claude.com/docs/en/api/errors?sdk=http).

Each code below is the value of `error.details.error_code` in the response body.

- `sandbox_egress_restricted` (HTTP status 403)

  The request came from a Claude sandbox with restricted network access, which is not allowed to make this request. Send it from outside the sandbox, or from a sandbox with unrestricted network access.

## Example

```bash
curl https://api.anthropic.com/v1/organizations/invites/$INVITE_ID \
    -X DELETE \
    -H 'anthropic-version: 2026-10-21' \
    -H "Authorization: Bearer $ANTHROPIC_API_KEY"
```

### Response (200)

```json
{
  "id": "invite_015gWxCN9Hfg2QhZwTK7Mdeu",
  "invite_id": "invite_015gWxCN9Hfg2QhZwTK7Mdeu",
  "type": "invite_deleted"
}
```