---
title: Delete Organization Webhook Endpoint
url: https://platform.claude.com/docs/en/api/beta/organization/webhooks/delete
---

# Delete Organization Webhook Endpoint

**DELETE** `/v1/organizations/webhooks/{webhook_endpoint_id}`

Delete an organization webhook endpoint.

Every request must include the beta header `anthropic-beta: webhooks-2026-10-07`. A request without it returns `404`, exactly as if this API did not exist. Anthropic turns organization webhook endpoints on for each organization; until yours is on, requests also return `404`. Organization webhook endpoints are in beta and are not available to organizations with HIPAA readiness enabled.

## Path parameters

- `webhook_endpoint_id: string`

  ID of the webhook endpoint.

  maxLength: 2048

## Headers

- `"anthropic-version": optional string`

  The version of the Claude API you want to use.

  Read more about versioning and our version history [here](https://platform.claude.com/docs/en/api/versioning?sdk=http).

- `"anthropic-beta": array of AnthropicBeta`

  This endpoint is in beta: requests must send `webhooks-2026-10-07` in this header.

  - `string`

  - `"computer-use-2024-10-22"`

  - `"computer-use-2025-01-24"`

  - `"output-128k-2025-02-19"`

  - `"mcp-client-2025-04-04"`

  - `"mcp-client-2025-11-20"`

  - `"dev-full-thinking-2025-05-14"`

  - `"interleaved-thinking-2025-05-14"`

  - `"code-execution-2025-05-22"`

  - `"context-1m-2025-08-07"`

  - `"context-management-2025-06-27"`

  - `"model-context-window-exceeded-2025-08-26"`

  - `"fast-mode-2026-02-01"`

  - `"output-300k-2026-03-24"`

  - `"user-profiles-2026-03-24"`

  - `"user-profiles-2026-08-18"`

  - `"user-profiles-2026-09-04"`

  - `"advisor-tool-2026-03-01"`

  - `"managed-agents-2026-04-01"`

  - `"dreaming-2026-04-21"`

  - `"thinking-token-count-2026-05-13"`

  - `"server-side-fallback-2026-06-01"`

  - `"server-side-fallback-2026-07-01"`

  - `"fallback-credit-2026-06-01"`

  - `"fallback-credit-2026-07-01"`

  - `"agent-memory-2026-07-22"`

  - `"mid-conversation-tool-changes-2026-07-01"`

  - `"compact-2026-01-12"`

  - `"computer-use-2025-11-24"`

  - `"mcp-tunnels-2026-06-22"`

  - `"structured-outputs-2025-11-13"`

  - `"task-budgets-2026-03-13"`

  - `"thinking-display-updates-2026-08-18"`

  - `"mid-conversation-output-config-2026-07-01"`

  - `"thinking-binding-controls-2026-08-01"`

  - `"mid-conversation-system-clear-at-2026-08-21"`

  - `"compact-2026-09-04"`

  - `"inline-tools-2026-09-15"`

  - `"mcp-client-2026-09-15"`

  - `"ce-plugins-2026-09-01"`

  - `"spend-limit-reads-2026-09-26"`

  - `"telemetry-destinations-2026-08-11"`

  - `"webhooks-2026-10-07"`

  - `"admin-user-sign-out-2026-10-08"`

  - `"message-threads-2026-08-12"`

  - `"analytics-usage-cost-2026-08-24"`

  - `"experimental-claude-tag-2026-10-21"`

  - `"admin-ip-allowlist-2026-10-22"`

  - `"ce-claude-code-managed-settings-2026-10-06"`

  - `"ce-connectors-2026-09-16"`

  - `"ce-project-tags-2026-10-09"`

  - `"efs-2026-10-01"`

  - `"google-managed-data-controls-2026-09-01"`

  - `"mcp-client-2026-11-21"`

  - `"platform-efs-attestation-2026-11-05"`

  - `"resumption-2026-10-08"`

  - `"thinking-display-titles-2026-12-01"`

  - `"user-profiles-billing-2026-10-01"`

## Returns

- `BetaDeletedOrganizationWebhookEndpoint object`

  A deleted organization webhook endpoint.

  - `type: "webhook_endpoint_deleted"`

    Always `webhook_endpoint_deleted`.

    default: webhook_endpoint_deleted

  - `webhook_endpoint_id: string`

    ID of the deleted webhook endpoint.

  - `id: string`

    **Deprecated**: Use `webhook_endpoint_id` instead; `id` always has the same value.

    ID of the deleted webhook endpoint.

## Errors

Any method can also return the general [HTTP errors](https://platform.claude.com/docs/en/api/errors?sdk=http).

Each code below is the value of `error.details.error_code` in the response body.

- `sandbox_egress_restricted` (HTTP status 403)

  The request came from a Claude sandbox with restricted network access, which is not allowed to make this request. Send it from outside the sandbox, or from a sandbox with unrestricted network access.

## Example

```bash
curl https://api.anthropic.com/v1/organizations/webhooks/$WEBHOOK_ENDPOINT_ID \
    -X DELETE \
    -H 'anthropic-version: 2026-10-21' \
    -H 'anthropic-beta: webhooks-2026-10-07' \
    -H "Authorization: Bearer $ANTHROPIC_API_KEY"
```

### Response (200)

```json
{
  "id": "id",
  "type": "webhook_endpoint_deleted",
  "webhook_endpoint_id": "webhook_endpoint_id"
}
```