---
title: Delete Plugin
url: https://platform.claude.com/docs/en/api/beta/organization/plugins/delete
---

# Delete Plugin

**DELETE** `/v1/organizations/plugins/{plugin_id}`

Permanently delete a Plugin and every version it holds, exactly as when an
administrator deletes it in claude.ai. The Plugin may belong to the organization or
to a member, including a member who has since left the organization. Do not delete a
Plugin only because your pipeline did not create it: a member or an administrator
might have added it in claude.ai.

An organization-owned Plugin's installation settings go with it; a member-owned
Plugin's shares are withdrawn and its owner no longer has it.

To take an organization-owned Plugin out of use reversibly, set its
organization-wide installation setting to `not_available` instead (and
remove or change any group settings, which override it for their members). Only a
Plugin in a `manual` marketplace can be deleted here; one synchronized from a
repository is removed by removing it from the repository (400).

**Accepted credentials:** an Admin API key with the `write:plugins` scope.

**Rate limit:** 60 requests per minute per organization, shared by all Plugins API requests that create, change, or delete something.

The `anthropic-beta: ce-plugins-2026-09-01` header is accepted but not required. A request without it must send `anthropic-version`. The Plugins API is available to Claude Enterprise organizations only. It is not available to Claude Platform (Claude Console) organizations, or to organizations with HIPAA readiness enabled.

## Path parameters

- `plugin_id: string`

  ID of the Plugin (prefixed `plugin_`).

## Headers

- `"anthropic-version": optional string`

  The version of the Claude API you want to use.

  Read more about versioning and our version history [here](https://platform.claude.com/docs/en/api/versioning?sdk=http).

- `"anthropic-beta": optional array of AnthropicBeta`

  Optional header to specify the beta version(s) you want to use.

  - `string`

  - `"computer-use-2024-10-22"`

  - `"computer-use-2025-01-24"`

  - `"output-128k-2025-02-19"`

  - `"mcp-client-2025-04-04"`

  - `"mcp-client-2025-11-20"`

  - `"dev-full-thinking-2025-05-14"`

  - `"interleaved-thinking-2025-05-14"`

  - `"code-execution-2025-05-22"`

  - `"context-1m-2025-08-07"`

  - `"context-management-2025-06-27"`

  - `"model-context-window-exceeded-2025-08-26"`

  - `"fast-mode-2026-02-01"`

  - `"output-300k-2026-03-24"`

  - `"user-profiles-2026-03-24"`

  - `"user-profiles-2026-08-18"`

  - `"user-profiles-2026-09-04"`

  - `"advisor-tool-2026-03-01"`

  - `"managed-agents-2026-04-01"`

  - `"dreaming-2026-04-21"`

  - `"thinking-token-count-2026-05-13"`

  - `"server-side-fallback-2026-06-01"`

  - `"server-side-fallback-2026-07-01"`

  - `"fallback-credit-2026-06-01"`

  - `"fallback-credit-2026-07-01"`

  - `"agent-memory-2026-07-22"`

  - `"mid-conversation-tool-changes-2026-07-01"`

  - `"compact-2026-01-12"`

  - `"computer-use-2025-11-24"`

  - `"mcp-tunnels-2026-06-22"`

  - `"structured-outputs-2025-11-13"`

  - `"task-budgets-2026-03-13"`

  - `"thinking-display-updates-2026-08-18"`

  - `"mid-conversation-output-config-2026-07-01"`

  - `"thinking-binding-controls-2026-08-01"`

  - `"mid-conversation-system-clear-at-2026-08-21"`

  - `"compact-2026-09-04"`

  - `"inline-tools-2026-09-15"`

  - `"mcp-client-2026-09-15"`

  - `"ce-plugins-2026-09-01"`

  - `"spend-limit-reads-2026-09-26"`

  - `"telemetry-destinations-2026-08-11"`

  - `"webhooks-2026-10-07"`

  - `"admin-user-sign-out-2026-10-08"`

  - `"message-threads-2026-08-12"`

  - `"analytics-usage-cost-2026-08-24"`

  - `"experimental-claude-tag-2026-10-21"`

  - `"admin-ip-allowlist-2026-10-22"`

  - `"ce-claude-code-managed-settings-2026-10-06"`

  - `"ce-connectors-2026-09-16"`

  - `"ce-project-tags-2026-10-09"`

  - `"efs-2026-10-01"`

  - `"google-managed-data-controls-2026-09-01"`

  - `"mcp-client-2026-11-21"`

  - `"platform-efs-attestation-2026-11-05"`

  - `"resumption-2026-10-08"`

  - `"thinking-display-titles-2026-12-01"`

  - `"user-profiles-billing-2026-10-01"`

## Returns

- `BetaDeletedPlugin object`

  - `type: "plugin_deleted"`

    Always `plugin_deleted`.

    default: plugin_deleted

  - `plugin_id: string`

    The deleted Plugin's ID.

  - `id: string`

    **Deprecated**: Use `plugin_id` instead; `id` always has the same value.

    The deleted Plugin's ID.

## Errors

Any method can also return the general [HTTP errors](https://platform.claude.com/docs/en/api/errors?sdk=http).

Each code below is the value of `error.details.error_code` in the response body.

- `cmek_key_disabled` (HTTP status 400)

  The workspace's customer-managed encryption key is disabled or revoked. Re-enable the key, then retry.

- `sandbox_egress_restricted` (HTTP status 403)

  The request came from a Claude sandbox with restricted network access, which is not allowed to make this request. Send it from outside the sandbox, or from a sandbox with unrestricted network access.

## Example

```bash
curl https://api.anthropic.com/v1/organizations/plugins/$PLUGIN_ID \
    -X DELETE \
    -H 'anthropic-version: 2026-10-21' \
    -H "Authorization: Bearer $ANTHROPIC_API_KEY"
```

### Response (200)

```json
{
  "id": "plugin_01JyHfbRkZvD1gW7oTqXc3Ne",
  "plugin_id": "plugin_01JyHfbRkZvD1gW7oTqXc3Ne",
  "type": "plugin_deleted"
}
```