---
title: Delete RBAC Group
url: https://platform.claude.com/docs/en/api/beta/organization/rbac_groups/delete
---

# Delete RBAC Group

**DELETE** `/v1/organizations/rbac_groups/{rbac_group_id}`

Delete an RBAC Group. Groups provisioned by an identity provider (source type `"scim"`) cannot be deleted via the API while a directory is connected.

The RBAC Groups API is available to Claude Enterprise organizations only.

## Path parameters

- `rbac_group_id: string`

  ID of the RBAC Group.

## Headers

- `"anthropic-version": optional string`

  The version of the Claude API you want to use.

  Read more about versioning and our version history [here](https://platform.claude.com/docs/en/api/versioning?sdk=http).

## Returns

- `BetaDeletedRBACGroup object`

  - `type: "rbac_group_deleted"`

    Deleted object type.

    For RBAC Groups, this is always `"rbac_group_deleted"`.

    default: rbac_group_deleted

  - `rbac_group_id: string`

    ID of the RBAC Group.

  - `id: string`

    **Deprecated**: Use `rbac_group_id` instead; `id` always has the same value.

    ID of the RBAC Group.

## Errors

Any method can also return the general [HTTP errors](https://platform.claude.com/docs/en/api/errors?sdk=http).

Each code below is the value of `error.details.error_code` in the response body.

- `rbac_group_grants_owner_access` (HTTP status 400)

  A role attached to an RBAC Group in the request grants owner access, so this API does not add members to that group (directly or through an invite), remove its members, or delete it. Make the change in the organization's admin settings in Claude.

- `rbac_group_owner_access_unconfirmed` (HTTP status 400)

  The API could not finish checking whether an RBAC Group in the request grants owner access, so it made no change. Retrying the same request will not help. Make the change in the organization's admin settings in Claude.

- `sandbox_egress_restricted` (HTTP status 403)

  The request came from a Claude sandbox with restricted network access, which is not allowed to make this request. Send it from outside the sandbox, or from a sandbox with unrestricted network access.

## Example

```bash
curl https://api.anthropic.com/v1/organizations/rbac_groups/$RBAC_GROUP_ID \
    -X DELETE \
    -H 'anthropic-version: 2026-10-21' \
    -H "Authorization: Bearer $ANTHROPIC_API_KEY"
```

### Response (200)

```json
{
  "id": "rbac_group_012rppKaSVsmTo6NqRDXQXNF",
  "rbac_group_id": "rbac_group_012rppKaSVsmTo6NqRDXQXNF",
  "type": "rbac_group_deleted"
}
```