---
title: Delete RBAC Group Claude Code Managed Settings
url: https://platform.claude.com/docs/en/api/beta/organization/claude_code/managed_settings/rbac_groups/delete
---

# Delete RBAC Group Claude Code Managed Settings

**DELETE** `/v1/organizations/claude_code/managed_settings/rbac_groups/{rbac_group_id}`

Delete an RBAC Group's Claude Code managed settings and remove the group from `rbac_group_order`.

A group with no settings returns `404` with the error code `rbac_group_managed_settings_not_found`. That code on a retry of a delete that returned `503` means the settings are gone.

**Accepted credentials:** an organization-level Admin API key with the `write:claude_code_managed_settings` scope.

Every request must include the beta header `anthropic-beta: ce-claude-code-managed-settings-2026-10-06`. A request without it, or from an organization not enabled for this beta, returns `404`. The Claude Code Managed Settings API is in beta and is available to Claude Enterprise organizations only.

A write that returns `503` may have applied. Retrying it is safe.

## Path parameters

- `rbac_group_id: string`

  The RBAC Group's ID, prefixed `rbac_group_`.

## Headers

- `"anthropic-version": optional string`

  The version of the Claude API you want to use.

  Read more about versioning and our version history [here](https://platform.claude.com/docs/en/api/versioning?sdk=http).

- `"anthropic-beta": array of AnthropicBeta`

  This endpoint is in beta: requests must send `ce-claude-code-managed-settings-2026-10-06` in this header.

  - `string`

  - `"computer-use-2024-10-22"`

  - `"computer-use-2025-01-24"`

  - `"output-128k-2025-02-19"`

  - `"mcp-client-2025-04-04"`

  - `"mcp-client-2025-11-20"`

  - `"dev-full-thinking-2025-05-14"`

  - `"interleaved-thinking-2025-05-14"`

  - `"code-execution-2025-05-22"`

  - `"context-1m-2025-08-07"`

  - `"context-management-2025-06-27"`

  - `"model-context-window-exceeded-2025-08-26"`

  - `"fast-mode-2026-02-01"`

  - `"output-300k-2026-03-24"`

  - `"user-profiles-2026-03-24"`

  - `"user-profiles-2026-08-18"`

  - `"user-profiles-2026-09-04"`

  - `"advisor-tool-2026-03-01"`

  - `"managed-agents-2026-04-01"`

  - `"dreaming-2026-04-21"`

  - `"thinking-token-count-2026-05-13"`

  - `"server-side-fallback-2026-06-01"`

  - `"server-side-fallback-2026-07-01"`

  - `"fallback-credit-2026-06-01"`

  - `"fallback-credit-2026-07-01"`

  - `"agent-memory-2026-07-22"`

  - `"mid-conversation-tool-changes-2026-07-01"`

  - `"compact-2026-01-12"`

  - `"computer-use-2025-11-24"`

  - `"mcp-tunnels-2026-06-22"`

  - `"structured-outputs-2025-11-13"`

  - `"task-budgets-2026-03-13"`

  - `"thinking-display-updates-2026-08-18"`

  - `"mid-conversation-output-config-2026-07-01"`

  - `"thinking-binding-controls-2026-08-01"`

  - `"mid-conversation-system-clear-at-2026-08-21"`

  - `"compact-2026-09-04"`

  - `"inline-tools-2026-09-15"`

  - `"mcp-client-2026-09-15"`

  - `"ce-plugins-2026-09-01"`

  - `"spend-limit-reads-2026-09-26"`

  - `"telemetry-destinations-2026-08-11"`

  - `"webhooks-2026-10-07"`

  - `"admin-user-sign-out-2026-10-08"`

  - `"message-threads-2026-08-12"`

  - `"analytics-usage-cost-2026-08-24"`

  - `"experimental-claude-tag-2026-10-21"`

  - `"admin-ip-allowlist-2026-10-22"`

  - `"ce-claude-code-managed-settings-2026-10-06"`

  - `"ce-connectors-2026-09-16"`

  - `"ce-project-tags-2026-10-09"`

  - `"efs-2026-10-01"`

  - `"google-managed-data-controls-2026-09-01"`

  - `"mcp-client-2026-11-21"`

  - `"platform-efs-attestation-2026-11-05"`

  - `"resumption-2026-10-08"`

  - `"thinking-display-titles-2026-12-01"`

  - `"user-profiles-billing-2026-10-01"`

## Returns

- `BetaDeletedClaudeCodeRBACGroupManagedSettings object`

  - `type: "claude_code_rbac_group_managed_settings_deleted"`

    Always `claude_code_rbac_group_managed_settings_deleted`.

    default: claude_code_rbac_group_managed_settings_deleted

  - `rbac_group_id: string`

    The RBAC Group's ID, prefixed `rbac_group_`.

## Errors

Any method can also return the general [HTTP errors](https://platform.claude.com/docs/en/api/errors?sdk=http).

Each code below is the value of `error.details.error_code` in the response body.

- `cmek_key_disabled` (HTTP status 400)

  The workspace's customer-managed encryption key is disabled or revoked. Re-enable the key, then retry.

- `settings_history_limit_exceeded` (HTTP status 400)

  The organization has reached its settings history limit, a cap on stored versions of its settings documents. Nothing in the API or claude.ai lowers the count, so contact support. Creating or deleting group settings, creating or clearing the default settings, and reordering are refused. Changing the mode still works, unless it would copy the organization settings into a new default.

- `sandbox_egress_restricted` (HTTP status 403)

  The request came from a Claude sandbox with restricted network access, which is not allowed to make this request. Send it from outside the sandbox, or from a sandbox with unrestricted network access.

- `rbac_group_managed_settings_not_found` (HTTP status 404)

  This RBAC Group has no Claude Code managed settings.

## Example

```bash
curl https://api.anthropic.com/v1/organizations/claude_code/managed_settings/rbac_groups/$RBAC_GROUP_ID \
    -X DELETE \
    -H 'anthropic-version: 2026-10-21' \
    -H 'anthropic-beta: ce-claude-code-managed-settings-2026-10-06' \
    -H "Authorization: Bearer $ANTHROPIC_API_KEY"
```

### Response (200)

```json
{
  "rbac_group_id": "rbac_group_012rppKaSVsmTo6NqRDXQXNF",
  "type": "claude_code_rbac_group_managed_settings_deleted"
}
```