---
title: Delete Service Account Workspace Member
url: https://platform.claude.com/docs/en/api/beta/organization/workspaces/service_accounts/remove
---

# Delete Service Account Workspace Member

**DELETE** `/v1/organizations/workspaces/{workspace_id}/service_accounts/{service_account_id}`

**Requires an OAuth access token with the `org:admin` scope**, from `ant auth login --scope org:admin` or a workload identity federation rule; Admin API keys are not accepted. See [Manage WIF with the Admin API](https://platform.claude.com/docs/en/manage-claude/wif-admin-api?sdk=http).

Remove a service account from a workspace.

Removal is idempotent (returns 200 even if the membership was already
removed). A DELETE against the implicit default-workspace membership
returns 200 but is a no-op and the membership persists; deleting an
explicit default-workspace row reverts to the implicit `workspace_user`
membership. Archived workspaces return 400.

## Path parameters

- `workspace_id: string`

  ID of the workspace.

- `service_account_id: string`

  ID of the service account.

## Headers

- `"anthropic-version": optional string`

  The version of the Claude API you want to use.

  Read more about versioning and our version history [here](https://platform.claude.com/docs/en/api/versioning?sdk=http).

- `"anthropic-beta": optional array of AnthropicBeta`

  Optional header to specify the beta version(s) you want to use.

  - `string`

  - `"computer-use-2024-10-22"`

  - `"computer-use-2025-01-24"`

  - `"output-128k-2025-02-19"`

  - `"mcp-client-2025-04-04"`

  - `"mcp-client-2025-11-20"`

  - `"dev-full-thinking-2025-05-14"`

  - `"interleaved-thinking-2025-05-14"`

  - `"code-execution-2025-05-22"`

  - `"context-1m-2025-08-07"`

  - `"context-management-2025-06-27"`

  - `"model-context-window-exceeded-2025-08-26"`

  - `"fast-mode-2026-02-01"`

  - `"output-300k-2026-03-24"`

  - `"user-profiles-2026-03-24"`

  - `"user-profiles-2026-08-18"`

  - `"user-profiles-2026-09-04"`

  - `"advisor-tool-2026-03-01"`

  - `"managed-agents-2026-04-01"`

  - `"dreaming-2026-04-21"`

  - `"thinking-token-count-2026-05-13"`

  - `"server-side-fallback-2026-06-01"`

  - `"server-side-fallback-2026-07-01"`

  - `"fallback-credit-2026-06-01"`

  - `"fallback-credit-2026-07-01"`

  - `"agent-memory-2026-07-22"`

  - `"mid-conversation-tool-changes-2026-07-01"`

  - `"compact-2026-01-12"`

  - `"computer-use-2025-11-24"`

  - `"mcp-tunnels-2026-06-22"`

  - `"structured-outputs-2025-11-13"`

  - `"task-budgets-2026-03-13"`

  - `"thinking-display-updates-2026-08-18"`

  - `"mid-conversation-output-config-2026-07-01"`

  - `"thinking-binding-controls-2026-08-01"`

  - `"mid-conversation-system-clear-at-2026-08-21"`

  - `"compact-2026-09-04"`

  - `"inline-tools-2026-09-15"`

  - `"mcp-client-2026-09-15"`

  - `"ce-plugins-2026-09-01"`

  - `"spend-limit-reads-2026-09-26"`

  - `"telemetry-destinations-2026-08-11"`

  - `"webhooks-2026-10-07"`

  - `"admin-user-sign-out-2026-10-08"`

  - `"message-threads-2026-08-12"`

  - `"analytics-usage-cost-2026-08-24"`

  - `"experimental-claude-tag-2026-10-21"`

  - `"admin-ip-allowlist-2026-10-22"`

  - `"ce-claude-code-managed-settings-2026-10-06"`

  - `"ce-connectors-2026-09-16"`

  - `"ce-project-tags-2026-10-09"`

  - `"efs-2026-10-01"`

  - `"google-managed-data-controls-2026-09-01"`

  - `"mcp-client-2026-11-21"`

  - `"platform-efs-attestation-2026-11-05"`

  - `"resumption-2026-10-08"`

  - `"thinking-display-titles-2026-12-01"`

  - `"user-profiles-billing-2026-10-01"`

## Returns

- `type: "service_account_workspace_member_deleted"`

  default: service_account_workspace_member_deleted

- `service_account_id: string`

  Tagged service account ID (`svac_...`) named in the delete request. Removal is idempotent; see the endpoint description for the implicit-membership no-op.

- `workspace_id: string`

  Tagged workspace ID (`wrkspc_...`) named in the delete request.

## Errors

Any method can also return the general [HTTP errors](https://platform.claude.com/docs/en/api/errors?sdk=http).

Each code below is the value of `error.details.error_code` in the response body.

- `sandbox_egress_restricted` (HTTP status 403)

  The request came from a Claude sandbox with restricted network access, which is not allowed to make this request. Send it from outside the sandbox, or from a sandbox with unrestricted network access.

## Example

```bash
curl https://api.anthropic.com/v1/organizations/workspaces/$WORKSPACE_ID/service_accounts/$SERVICE_ACCOUNT_ID \
    -X DELETE \
    -H 'anthropic-version: 2026-10-21' \
    -H "Authorization: Bearer $ANTHROPIC_API_KEY"
```

### Response (200)

```json
{
  "service_account_id": "service_account_id",
  "type": "service_account_workspace_member_deleted",
  "workspace_id": "workspace_id"
}
```