---
title: Delete Session (Amazon Bedrock)
url: https://platform.claude.com/docs/en/api/beta/bedrock/sessions/delete
---

# Delete Session (Amazon Bedrock)

**DELETE** `/anthropic/v1/sessions/{session_id}`

Delete Session

## Path parameters

- `session_id: string`

  Unique identifier of the session to delete.

## Headers

- `"anthropic-version": optional string`

  The version of the Claude API you want to use.

  Read more about versioning and our version history [here](https://platform.claude.com/docs/en/api/versioning?sdk=http).

- `"anthropic-beta": optional array of AnthropicBeta`

  This endpoint is in beta: requests must send `managed-agents-2026-04-01` in this header.

  - `string`

  - `"computer-use-2024-10-22"`

  - `"computer-use-2025-01-24"`

  - `"output-128k-2025-02-19"`

  - `"mcp-client-2025-04-04"`

  - `"mcp-client-2025-11-20"`

  - `"dev-full-thinking-2025-05-14"`

  - `"interleaved-thinking-2025-05-14"`

  - `"code-execution-2025-05-22"`

  - `"context-1m-2025-08-07"`

  - `"context-management-2025-06-27"`

  - `"model-context-window-exceeded-2025-08-26"`

  - `"fast-mode-2026-02-01"`

  - `"output-300k-2026-03-24"`

  - `"user-profiles-2026-03-24"`

  - `"user-profiles-2026-08-18"`

  - `"user-profiles-2026-09-04"`

  - `"advisor-tool-2026-03-01"`

  - `"managed-agents-2026-04-01"`

  - `"dreaming-2026-04-21"`

  - `"thinking-token-count-2026-05-13"`

  - `"server-side-fallback-2026-06-01"`

  - `"server-side-fallback-2026-07-01"`

  - `"fallback-credit-2026-06-01"`

  - `"fallback-credit-2026-07-01"`

  - `"agent-memory-2026-07-22"`

  - `"mid-conversation-tool-changes-2026-07-01"`

  - `"compact-2026-01-12"`

  - `"computer-use-2025-11-24"`

  - `"mcp-tunnels-2026-06-22"`

  - `"structured-outputs-2025-11-13"`

  - `"task-budgets-2026-03-13"`

  - `"thinking-display-updates-2026-08-18"`

  - `"mid-conversation-output-config-2026-07-01"`

  - `"thinking-binding-controls-2026-08-01"`

  - `"mid-conversation-system-clear-at-2026-08-21"`

  - `"compact-2026-09-04"`

  - `"inline-tools-2026-09-15"`

  - `"mcp-client-2026-09-15"`

  - `"ce-plugins-2026-09-01"`

  - `"spend-limit-reads-2026-09-26"`

  - `"telemetry-destinations-2026-08-11"`

  - `"webhooks-2026-10-07"`

  - `"admin-user-sign-out-2026-10-08"`

  - `"message-threads-2026-08-12"`

  - `"analytics-usage-cost-2026-08-24"`

  - `"experimental-claude-tag-2026-10-21"`

  - `"admin-ip-allowlist-2026-10-22"`

  - `"ce-claude-code-managed-settings-2026-10-06"`

  - `"ce-connectors-2026-09-16"`

  - `"ce-project-tags-2026-10-09"`

  - `"efs-2026-10-01"`

  - `"google-managed-data-controls-2026-09-01"`

  - `"mcp-client-2026-11-21"`

  - `"platform-efs-attestation-2026-11-05"`

  - `"resumption-2026-10-08"`

  - `"thinking-display-titles-2026-12-01"`

  - `"user-profiles-billing-2026-10-01"`

## Returns

- `BetaManagedAgentsDeletedSession object`

  Confirmation that a `session` has been permanently deleted.

  - `type: "session_deleted"`

  - `session_id: string`

    ID of the deleted session.

  - `id: string`

    **Deprecated**: Use `session_id` instead.

## Example

```bash
curl https://bedrock.$AWS_REGION.amazonaws.com/anthropic/v1/sessions/$SESSION_ID \
    -X DELETE \
    -H 'anthropic-version: 2026-10-21' \
    -H 'anthropic-beta: managed-agents-2026-04-01' \
    --aws-sigv4 "aws:amz:$AWS_REGION:bedrock" \
    --user "$AWS_ACCESS_KEY_ID:$AWS_SECRET_ACCESS_KEY" \
    -H "x-amz-security-token: $AWS_SESSION_TOKEN"
```

### Response (200)

```json
{
  "id": "sesn_011CZkZAtmR3yMPDzynEDxu7",
  "session_id": "sesn_011CZkZAtmR3yMPDzynEDxu7",
  "type": "session_deleted"
}
```