---
title: Delete Session
url: https://platform.claude.com/docs/en/api/beta/sessions/delete
---

# Delete Session

See the [Amazon Bedrock version](/docs/en/api/http/beta/bedrock/sessions/delete.md) of this page.

**DELETE** `/v1/sessions/{session_id}`

Delete Session

## Path parameters

- `session_id: string`

## Headers

- `"anthropic-version": optional string`

  The version of the Claude API you want to use.

  Read more about versioning and our version history [here](https://platform.claude.com/docs/en/api/versioning?sdk=http).

- `"anthropic-beta": optional array of AnthropicBeta`

  This endpoint is in beta: requests must send `managed-agents-2026-04-01` in this header.

  - `string`

  - `"computer-use-2024-10-22"`

  - `"computer-use-2025-01-24"`

  - `"output-128k-2025-02-19"`

  - `"mcp-client-2025-04-04"`

  - `"mcp-client-2025-11-20"`

  - `"dev-full-thinking-2025-05-14"`

  - `"interleaved-thinking-2025-05-14"`

  - `"code-execution-2025-05-22"`

  - `"context-1m-2025-08-07"`

  - `"context-management-2025-06-27"`

  - `"model-context-window-exceeded-2025-08-26"`

  - `"fast-mode-2026-02-01"`

  - `"output-300k-2026-03-24"`

  - `"user-profiles-2026-03-24"`

  - `"user-profiles-2026-08-18"`

  - `"user-profiles-2026-09-04"`

  - `"advisor-tool-2026-03-01"`

  - `"managed-agents-2026-04-01"`

  - `"dreaming-2026-04-21"`

  - `"thinking-token-count-2026-05-13"`

  - `"server-side-fallback-2026-06-01"`

  - `"server-side-fallback-2026-07-01"`

  - `"fallback-credit-2026-06-01"`

  - `"fallback-credit-2026-07-01"`

  - `"agent-memory-2026-07-22"`

  - `"mid-conversation-tool-changes-2026-07-01"`

  - `"compact-2026-01-12"`

  - `"computer-use-2025-11-24"`

  - `"mcp-tunnels-2026-06-22"`

  - `"structured-outputs-2025-11-13"`

  - `"task-budgets-2026-03-13"`

  - `"thinking-display-updates-2026-08-18"`

  - `"mid-conversation-output-config-2026-07-01"`

  - `"thinking-binding-controls-2026-08-01"`

  - `"mid-conversation-system-clear-at-2026-08-21"`

  - `"compact-2026-09-04"`

  - `"inline-tools-2026-09-15"`

  - `"mcp-client-2026-09-15"`

  - `"ce-plugins-2026-09-01"`

  - `"spend-limit-reads-2026-09-26"`

  - `"telemetry-destinations-2026-08-11"`

  - `"webhooks-2026-10-07"`

  - `"admin-user-sign-out-2026-10-08"`

  - `"message-threads-2026-08-12"`

  - `"analytics-usage-cost-2026-08-24"`

  - `"experimental-claude-tag-2026-10-21"`

  - `"admin-ip-allowlist-2026-10-22"`

  - `"ce-claude-code-managed-settings-2026-10-06"`

  - `"ce-connectors-2026-09-16"`

  - `"ce-project-tags-2026-10-09"`

  - `"efs-2026-10-01"`

  - `"google-managed-data-controls-2026-09-01"`

  - `"mcp-client-2026-11-21"`

  - `"platform-efs-attestation-2026-11-05"`

  - `"resumption-2026-10-08"`

  - `"thinking-display-titles-2026-12-01"`

  - `"user-profiles-billing-2026-10-01"`

- `"anthropic-workspace-id": optional string`

  Optional header to select the Workspace for this request. The value is a Workspace ID (for example, `wrkspc_011CZkZaBF1tNoB5wlCeusgy`).

  Only needed for credentials that can act on more than one Workspace. A credential that belongs to a specific Workspace may omit it; if sent, it must match that Workspace.

## Returns

- `BetaManagedAgentsDeletedSession object`

  Confirmation that a `session` has been permanently deleted.

  - `type: "session_deleted"`

  - `session_id: string`

    ID of the deleted session.

  - `id: string`

    **Deprecated**: Use `session_id` instead.

## Example

```bash
curl https://api.anthropic.com/v1/sessions/$SESSION_ID \
    -X DELETE \
    -H 'anthropic-version: 2026-10-21' \
    -H 'anthropic-beta: managed-agents-2026-04-01' \
    -H "Authorization: Bearer $ANTHROPIC_API_KEY"
```

### Response (200)

```json
{
  "id": "sesn_011CZkZAtmR3yMPDzynEDxu7",
  "session_id": "sesn_011CZkZAtmR3yMPDzynEDxu7",
  "type": "session_deleted"
}
```

## Example (Claude Platform on AWS)

```bash
curl https://aws-external-anthropic.$AWS_REGION.api.aws/v1/sessions/$SESSION_ID \
    -X DELETE \
    -H 'anthropic-version: 2026-10-21' \
    -H 'anthropic-beta: managed-agents-2026-04-01' \
    --aws-sigv4 "aws:amz:$AWS_REGION:aws-external-anthropic" \
    --user "$AWS_ACCESS_KEY_ID:$AWS_SECRET_ACCESS_KEY" \
    -H "x-amz-security-token: $AWS_SESSION_TOKEN" \
    -H "anthropic-workspace-id: $ANTHROPIC_AWS_WORKSPACE_ID"
```

## Example (Google Cloud, Anthropic managed)

```bash
curl https://claude.googleapis.com/v1/projects/$ANTHROPIC_GOOGLE_CLOUD_PROJECT/locations/global/workspaces/$ANTHROPIC_GOOGLE_CLOUD_WORKSPACE_ID/invoke/v1/sessions/$SESSION_ID \
    -X DELETE \
    -H 'anthropic-version: 2026-10-21' \
    -H 'anthropic-beta: managed-agents-2026-04-01' \
    -H "Authorization: Bearer $(gcloud auth application-default print-access-token)"
```