---
title: Delete Session Resource
url: https://platform.claude.com/docs/en/api/beta/sessions/resources/delete
---

# Delete Session Resource

**DELETE** `/v1/sessions/{session_id}/resources/{resource_id}`

Delete Session Resource

## Path parameters

- `session_id: string`

- `resource_id: string`

## Headers

- `"anthropic-version": optional string`

  The version of the Claude API you want to use.

  Read more about versioning and our version history [here](https://platform.claude.com/docs/en/api/versioning?sdk=http).

- `"anthropic-beta": optional array of AnthropicBeta`

  This endpoint is in beta: requests must send `managed-agents-2026-04-01` in this header.

  - `string`

  - `"computer-use-2024-10-22"`

  - `"computer-use-2025-01-24"`

  - `"output-128k-2025-02-19"`

  - `"mcp-client-2025-04-04"`

  - `"mcp-client-2025-11-20"`

  - `"dev-full-thinking-2025-05-14"`

  - `"interleaved-thinking-2025-05-14"`

  - `"code-execution-2025-05-22"`

  - `"context-1m-2025-08-07"`

  - `"context-management-2025-06-27"`

  - `"model-context-window-exceeded-2025-08-26"`

  - `"fast-mode-2026-02-01"`

  - `"output-300k-2026-03-24"`

  - `"user-profiles-2026-03-24"`

  - `"user-profiles-2026-08-18"`

  - `"user-profiles-2026-09-04"`

  - `"advisor-tool-2026-03-01"`

  - `"managed-agents-2026-04-01"`

  - `"dreaming-2026-04-21"`

  - `"thinking-token-count-2026-05-13"`

  - `"server-side-fallback-2026-06-01"`

  - `"server-side-fallback-2026-07-01"`

  - `"fallback-credit-2026-06-01"`

  - `"fallback-credit-2026-07-01"`

  - `"agent-memory-2026-07-22"`

  - `"mid-conversation-tool-changes-2026-07-01"`

  - `"compact-2026-01-12"`

  - `"computer-use-2025-11-24"`

  - `"mcp-tunnels-2026-06-22"`

  - `"structured-outputs-2025-11-13"`

  - `"task-budgets-2026-03-13"`

  - `"thinking-display-updates-2026-08-18"`

  - `"mid-conversation-output-config-2026-07-01"`

  - `"thinking-binding-controls-2026-08-01"`

  - `"mid-conversation-system-clear-at-2026-08-21"`

  - `"compact-2026-09-04"`

  - `"inline-tools-2026-09-15"`

  - `"mcp-client-2026-09-15"`

  - `"ce-plugins-2026-09-01"`

  - `"spend-limit-reads-2026-09-26"`

  - `"telemetry-destinations-2026-08-11"`

  - `"webhooks-2026-10-07"`

  - `"admin-user-sign-out-2026-10-08"`

  - `"message-threads-2026-08-12"`

  - `"analytics-usage-cost-2026-08-24"`

  - `"experimental-claude-tag-2026-10-21"`

  - `"admin-ip-allowlist-2026-10-22"`

  - `"ce-claude-code-managed-settings-2026-10-06"`

  - `"ce-connectors-2026-09-16"`

  - `"ce-project-tags-2026-10-09"`

  - `"efs-2026-10-01"`

  - `"google-managed-data-controls-2026-09-01"`

  - `"mcp-client-2026-11-21"`

  - `"platform-efs-attestation-2026-11-05"`

  - `"resumption-2026-10-08"`

  - `"thinking-display-titles-2026-12-01"`

  - `"user-profiles-billing-2026-10-01"`

- `"anthropic-workspace-id": optional string`

  Optional header to select the Workspace for this request. The value is a Workspace ID (for example, `wrkspc_011CZkZaBF1tNoB5wlCeusgy`).

  Only needed for credentials that can act on more than one Workspace. A credential that belongs to a specific Workspace may omit it; if sent, it must match that Workspace.

## Returns

- `BetaManagedAgentsDeleteSessionResource object`

  Confirmation of resource deletion.

  - `type: "session_resource_deleted"`

  - `session_resource_id: string`

    ID of the deleted session resource.

  - `id: string`

    **Deprecated**: Use `session_resource_id` instead; `id` always has the same value.

## Example

```bash
curl https://api.anthropic.com/v1/sessions/$SESSION_ID/resources/$RESOURCE_ID \
    -X DELETE \
    -H 'anthropic-version: 2026-10-21' \
    -H 'anthropic-beta: managed-agents-2026-04-01' \
    -H "Authorization: Bearer $ANTHROPIC_API_KEY"
```

### Response (200)

```json
{
  "id": "sesrsc_011CZkZBJq5dWxk9fVLNcPht",
  "session_resource_id": "sesrsc_011CZkZBJq5dWxk9fVLNcPht",
  "type": "session_resource_deleted"
}
```

## Example (Claude Platform on AWS)

```bash
curl https://aws-external-anthropic.$AWS_REGION.api.aws/v1/sessions/$SESSION_ID/resources/$RESOURCE_ID \
    -X DELETE \
    -H 'anthropic-version: 2026-10-21' \
    -H 'anthropic-beta: managed-agents-2026-04-01' \
    --aws-sigv4 "aws:amz:$AWS_REGION:aws-external-anthropic" \
    --user "$AWS_ACCESS_KEY_ID:$AWS_SECRET_ACCESS_KEY" \
    -H "x-amz-security-token: $AWS_SESSION_TOKEN" \
    -H "anthropic-workspace-id: $ANTHROPIC_AWS_WORKSPACE_ID"
```

## Example (Google Cloud, Anthropic managed)

```bash
curl https://claude.googleapis.com/v1/projects/$ANTHROPIC_GOOGLE_CLOUD_PROJECT/locations/global/workspaces/$ANTHROPIC_GOOGLE_CLOUD_WORKSPACE_ID/invoke/v1/sessions/$SESSION_ID/resources/$RESOURCE_ID \
    -X DELETE \
    -H 'anthropic-version: 2026-10-21' \
    -H 'anthropic-beta: managed-agents-2026-04-01' \
    -H "Authorization: Bearer $(gcloud auth application-default print-access-token)"
```