---
title: Delete Skill
url: https://platform.claude.com/docs/en/api/beta/skills/delete
---

# Delete Skill

**DELETE** `/v1/skills/{skill_id}`

Delete Skill

## Path parameters

- `skill_id: string`

  Unique identifier for the skill.

  The format and length of IDs may change over time.

## Headers

- `"anthropic-version": optional string`

  The version of the Claude API you want to use.

  Read more about versioning and our version history [here](https://platform.claude.com/docs/en/api/versioning?sdk=http).

- `"anthropic-beta": optional array of AnthropicBeta`

  Optional header to specify the beta version(s) you want to use.

  - `string`

  - `"computer-use-2024-10-22"`

  - `"computer-use-2025-01-24"`

  - `"output-128k-2025-02-19"`

  - `"mcp-client-2025-04-04"`

  - `"mcp-client-2025-11-20"`

  - `"dev-full-thinking-2025-05-14"`

  - `"interleaved-thinking-2025-05-14"`

  - `"code-execution-2025-05-22"`

  - `"context-1m-2025-08-07"`

  - `"context-management-2025-06-27"`

  - `"model-context-window-exceeded-2025-08-26"`

  - `"fast-mode-2026-02-01"`

  - `"output-300k-2026-03-24"`

  - `"user-profiles-2026-03-24"`

  - `"user-profiles-2026-08-18"`

  - `"user-profiles-2026-09-04"`

  - `"advisor-tool-2026-03-01"`

  - `"managed-agents-2026-04-01"`

  - `"dreaming-2026-04-21"`

  - `"thinking-token-count-2026-05-13"`

  - `"server-side-fallback-2026-06-01"`

  - `"server-side-fallback-2026-07-01"`

  - `"fallback-credit-2026-06-01"`

  - `"fallback-credit-2026-07-01"`

  - `"agent-memory-2026-07-22"`

  - `"mid-conversation-tool-changes-2026-07-01"`

  - `"compact-2026-01-12"`

  - `"computer-use-2025-11-24"`

  - `"mcp-tunnels-2026-06-22"`

  - `"structured-outputs-2025-11-13"`

  - `"task-budgets-2026-03-13"`

  - `"thinking-display-updates-2026-08-18"`

  - `"mid-conversation-output-config-2026-07-01"`

  - `"thinking-binding-controls-2026-08-01"`

  - `"mid-conversation-system-clear-at-2026-08-21"`

  - `"compact-2026-09-04"`

  - `"inline-tools-2026-09-15"`

  - `"mcp-client-2026-09-15"`

  - `"ce-plugins-2026-09-01"`

  - `"spend-limit-reads-2026-09-26"`

  - `"telemetry-destinations-2026-08-11"`

  - `"webhooks-2026-10-07"`

  - `"admin-user-sign-out-2026-10-08"`

  - `"message-threads-2026-08-12"`

  - `"analytics-usage-cost-2026-08-24"`

  - `"experimental-claude-tag-2026-10-21"`

  - `"admin-ip-allowlist-2026-10-22"`

  - `"ce-claude-code-managed-settings-2026-10-06"`

  - `"ce-connectors-2026-09-16"`

  - `"ce-project-tags-2026-10-09"`

  - `"efs-2026-10-01"`

  - `"google-managed-data-controls-2026-09-01"`

  - `"mcp-client-2026-11-21"`

  - `"platform-efs-attestation-2026-11-05"`

  - `"resumption-2026-10-08"`

  - `"thinking-display-titles-2026-12-01"`

  - `"user-profiles-billing-2026-10-01"`

- `"anthropic-workspace-id": optional string`

  Optional header to select the Workspace for this request. The value is a Workspace ID (for example, `wrkspc_011CZkZaBF1tNoB5wlCeusgy`).

  Only needed for credentials that can act on more than one Workspace. A credential that belongs to a specific Workspace may omit it; if sent, it must match that Workspace.

## Returns

- `BetaDeletedSkill object`

  - `type: "skill_deleted"`

    Deleted object type.

    For Skills, this is always `"skill_deleted"`.

    default: skill_deleted

  - `skill_id: string`

    ID of the deleted Skill.

  - `id: string`

    **Deprecated**: Use `skill_id` instead; `id` always has the same value.

    Unique identifier for the skill.

    The format and length of IDs may change over time.

## Errors

Any method can also return the general [HTTP errors](https://platform.claude.com/docs/en/api/errors?sdk=http).

Each code below is the value of `error.details.error_code` in the response body.

- `claude_code_key_creator_not_member` (HTTP status 400)

  The API key belongs to the Claude Code workspace, and the user who created it is no longer a member of the organization or of that workspace.

- `organization_on_hold` (HTTP status 400)

  Anthropic has disabled the organization for trust and safety reasons. An organization disabled for any other reason, such as billing, does not get this code. `appeal_url`, when present, is where the organization can appeal.

## Example

```bash
curl https://api.anthropic.com/v1/skills/$SKILL_ID \
    -X DELETE \
    -H 'anthropic-version: 2026-10-21' \
    -H "Authorization: Bearer $ANTHROPIC_API_KEY"
```

### Response (200)

```json
{
  "id": "skill_01JAbcdefghijklmnopqrstuvw",
  "skill_id": "skill_01JAbcdefghijklmnopqrstuvw",
  "type": "skill_deleted"
}
```

## Example (Claude Platform on AWS)

```bash
curl https://aws-external-anthropic.$AWS_REGION.api.aws/v1/skills/$SKILL_ID \
    -X DELETE \
    -H 'anthropic-version: 2026-10-21' \
    --aws-sigv4 "aws:amz:$AWS_REGION:aws-external-anthropic" \
    --user "$AWS_ACCESS_KEY_ID:$AWS_SECRET_ACCESS_KEY" \
    -H "x-amz-security-token: $AWS_SESSION_TOKEN" \
    -H "anthropic-workspace-id: $ANTHROPIC_AWS_WORKSPACE_ID"
```

## Example (Google Cloud, Anthropic managed)

```bash
curl https://claude.googleapis.com/v1/projects/$ANTHROPIC_GOOGLE_CLOUD_PROJECT/locations/global/workspaces/$ANTHROPIC_GOOGLE_CLOUD_WORKSPACE_ID/invoke/v1/skills/$SKILL_ID \
    -X DELETE \
    -H 'anthropic-version: 2026-10-21' \
    -H "Authorization: Bearer $(gcloud auth application-default print-access-token)"
```

## Example (Microsoft Foundry)

```bash
curl https://$ANTHROPIC_FOUNDRY_RESOURCE.services.ai.azure.com/anthropic/v1/skills/$SKILL_ID \
    -X DELETE \
    -H 'anthropic-version: 2026-10-21' \
    -H "api-key: $ANTHROPIC_FOUNDRY_API_KEY"
```