---
title: Delete Skill Version
url: https://platform.claude.com/docs/en/api/beta/skills/versions/delete
---

# Delete Skill Version

**DELETE** `/v1/skills/{skill_id}/versions/{version}`

Delete Skill Version

## Path parameters

- `skill_id: string`

  Unique identifier for the skill.

  The format and length of IDs may change over time.

- `version: string`

  Identifies the skill version by its version ID.

  Requests carrying the `skills-2025-10-02` beta header address versions by their Unix epoch timestamp instead (e.g., "1759178010641129").

## Headers

- `"anthropic-version": optional string`

  The version of the Claude API you want to use.

  Read more about versioning and our version history [here](https://platform.claude.com/docs/en/api/versioning?sdk=http).

- `"anthropic-beta": optional array of AnthropicBeta`

  Optional header to specify the beta version(s) you want to use.

  - `string`

  - `"computer-use-2024-10-22"`

  - `"computer-use-2025-01-24"`

  - `"output-128k-2025-02-19"`

  - `"mcp-client-2025-04-04"`

  - `"mcp-client-2025-11-20"`

  - `"dev-full-thinking-2025-05-14"`

  - `"interleaved-thinking-2025-05-14"`

  - `"code-execution-2025-05-22"`

  - `"context-1m-2025-08-07"`

  - `"context-management-2025-06-27"`

  - `"model-context-window-exceeded-2025-08-26"`

  - `"fast-mode-2026-02-01"`

  - `"output-300k-2026-03-24"`

  - `"user-profiles-2026-03-24"`

  - `"user-profiles-2026-08-18"`

  - `"user-profiles-2026-09-04"`

  - `"advisor-tool-2026-03-01"`

  - `"managed-agents-2026-04-01"`

  - `"dreaming-2026-04-21"`

  - `"thinking-token-count-2026-05-13"`

  - `"server-side-fallback-2026-06-01"`

  - `"server-side-fallback-2026-07-01"`

  - `"fallback-credit-2026-06-01"`

  - `"fallback-credit-2026-07-01"`

  - `"agent-memory-2026-07-22"`

  - `"mid-conversation-tool-changes-2026-07-01"`

  - `"compact-2026-01-12"`

  - `"computer-use-2025-11-24"`

  - `"mcp-tunnels-2026-06-22"`

  - `"structured-outputs-2025-11-13"`

  - `"task-budgets-2026-03-13"`

  - `"thinking-display-updates-2026-08-18"`

  - `"mid-conversation-output-config-2026-07-01"`

  - `"thinking-binding-controls-2026-08-01"`

  - `"mid-conversation-system-clear-at-2026-08-21"`

  - `"compact-2026-09-04"`

  - `"inline-tools-2026-09-15"`

  - `"mcp-client-2026-09-15"`

  - `"ce-plugins-2026-09-01"`

  - `"spend-limit-reads-2026-09-26"`

  - `"telemetry-destinations-2026-08-11"`

  - `"webhooks-2026-10-07"`

  - `"admin-user-sign-out-2026-10-08"`

  - `"message-threads-2026-08-12"`

  - `"analytics-usage-cost-2026-08-24"`

  - `"experimental-claude-tag-2026-10-21"`

  - `"admin-ip-allowlist-2026-10-22"`

  - `"ce-claude-code-managed-settings-2026-10-06"`

  - `"ce-connectors-2026-09-16"`

  - `"ce-project-tags-2026-10-09"`

  - `"efs-2026-10-01"`

  - `"google-managed-data-controls-2026-09-01"`

  - `"mcp-client-2026-11-21"`

  - `"platform-efs-attestation-2026-11-05"`

  - `"resumption-2026-10-08"`

  - `"thinking-display-titles-2026-12-01"`

  - `"user-profiles-billing-2026-10-01"`

- `"anthropic-workspace-id": optional string`

  Optional header to select the Workspace for this request. The value is a Workspace ID (for example, `wrkspc_011CZkZaBF1tNoB5wlCeusgy`).

  Only needed for credentials that can act on more than one Workspace. A credential that belongs to a specific Workspace may omit it; if sent, it must match that Workspace.

## Returns

- `BetaDeletedSkillVersion object`

  - `type: "skill_version_deleted"`

    Deleted object type.

    For Skill Versions, this is always `"skill_version_deleted"`.

    default: skill_version_deleted

  - `skill_version_id: string`

    ID of the deleted Skill Version.

  - `id: string`

    **Deprecated**: Use `skill_version_id` instead; `id` always has the same value.

    Unique identifier for this Skill Version. The id addresses the version in
    paths and pins it in references.

## Errors

Any method can also return the general [HTTP errors](https://platform.claude.com/docs/en/api/errors?sdk=http).

Each code below is the value of `error.details.error_code` in the response body.

- `claude_code_key_creator_not_member` (HTTP status 400)

  The API key belongs to the Claude Code workspace, and the user who created it is no longer a member of the organization or of that workspace.

- `organization_on_hold` (HTTP status 400)

  Anthropic has disabled the organization for trust and safety reasons. An organization disabled for any other reason, such as billing, does not get this code. `appeal_url`, when present, is where the organization can appeal.

## Example

```bash
curl https://api.anthropic.com/v1/skills/$SKILL_ID/versions/$VERSION \
    -X DELETE \
    -H 'anthropic-version: 2026-10-21' \
    -H "Authorization: Bearer $ANTHROPIC_API_KEY"
```

### Response (200)

```json
{
  "id": "id",
  "skill_version_id": "skill_version_id",
  "type": "skill_version_deleted"
}
```

## Example (Claude Platform on AWS)

```bash
curl https://aws-external-anthropic.$AWS_REGION.api.aws/v1/skills/$SKILL_ID/versions/$VERSION \
    -X DELETE \
    -H 'anthropic-version: 2026-10-21' \
    --aws-sigv4 "aws:amz:$AWS_REGION:aws-external-anthropic" \
    --user "$AWS_ACCESS_KEY_ID:$AWS_SECRET_ACCESS_KEY" \
    -H "x-amz-security-token: $AWS_SESSION_TOKEN" \
    -H "anthropic-workspace-id: $ANTHROPIC_AWS_WORKSPACE_ID"
```

## Example (Google Cloud, Anthropic managed)

```bash
curl https://claude.googleapis.com/v1/projects/$ANTHROPIC_GOOGLE_CLOUD_PROJECT/locations/global/workspaces/$ANTHROPIC_GOOGLE_CLOUD_WORKSPACE_ID/invoke/v1/skills/$SKILL_ID/versions/$VERSION \
    -X DELETE \
    -H 'anthropic-version: 2026-10-21' \
    -H "Authorization: Bearer $(gcloud auth application-default print-access-token)"
```

## Example (Microsoft Foundry)

```bash
curl https://$ANTHROPIC_FOUNDRY_RESOURCE.services.ai.azure.com/anthropic/v1/skills/$SKILL_ID/versions/$VERSION \
    -X DELETE \
    -H 'anthropic-version: 2026-10-21' \
    -H "api-key: $ANTHROPIC_FOUNDRY_API_KEY"
```