---
title: Delete Spend Limit
url: https://platform.claude.com/docs/en/api/beta/organization/spend_limits/delete
---

# Delete Spend Limit

**DELETE** `/v1/organizations/spend_limits/{spend_limit_id}`

Delete a spend limit.

For a Claude Enterprise organization, this deletes a per-user override, and
the member falls back to any inherited spend limit at that period. Its
seat-tier, group, and organization-level rows cannot be deleted via this
endpoint. A Claude Console organization deletes its organization and
workspace limits, but not its `usage_tier` limit. Deleting organization and
workspace limits through the API is in an early access preview.

## Path parameters

- `spend_limit_id: string`

  ID of the Spend Limit.

## Headers

- `"anthropic-version": optional string`

  The version of the Claude API you want to use.

  Read more about versioning and our version history [here](https://platform.claude.com/docs/en/api/versioning?sdk=http).

## Returns

- `type: "spend_limit_deleted"`

  default: spend_limit_deleted

- `spend_limit_id: string`

  ID of the deleted spend limit.

- `id: string`

  **Deprecated**: Use `spend_limit_id` instead; `id` always has the same value.

## Errors

Any method can also return the general [HTTP errors](https://platform.claude.com/docs/en/api/errors?sdk=http).

Each code below is the value of `error.details.error_code` in the response body.

- `sandbox_egress_restricted` (HTTP status 403)

  The request came from a Claude sandbox with restricted network access, which is not allowed to make this request. Send it from outside the sandbox, or from a sandbox with unrestricted network access.

- `spend_limits_admin_api_writes_not_enabled` (HTTP status 403)

  The organization cannot retrieve, set or delete spend limits with an Admin API credential.

## Example

```bash
curl https://api.anthropic.com/v1/organizations/spend_limits/$SPEND_LIMIT_ID \
    -X DELETE \
    -H 'anthropic-version: 2026-10-21' \
    -H "Authorization: Bearer $ANTHROPIC_API_KEY"
```

### Response (200)

```json
{
  "id": "id",
  "spend_limit_id": "spend_limit_id",
  "type": "spend_limit_deleted"
}
```