---
title: Delete User Profile
url: https://platform.claude.com/docs/en/api/beta/user_profiles/delete
---

# Delete User Profile

**DELETE** `/v1/user_profiles/{user_profile_id}`

Delete a user profile, for example when the end customer closes their account.

Stop sending the profile's ID first. See the [User profiles guide](https://platform.claude.com/docs/en/manage-claude/user-profiles?sdk=http#delete-a-profile) for what happens after a delete.

## Path parameters

- `user_profile_id: string`

  The ID of the user profile to delete (`uprof_...`).

## Headers

- `"anthropic-version": optional string`

  The version of the Claude API you want to use.

  Read more about versioning and our version history [here](https://platform.claude.com/docs/en/api/versioning?sdk=http).

- `"anthropic-beta": optional array of AnthropicBeta`

  Optional header to specify the beta version(s) you want to use.

  - `string`

  - `"computer-use-2024-10-22"`

  - `"computer-use-2025-01-24"`

  - `"output-128k-2025-02-19"`

  - `"mcp-client-2025-04-04"`

  - `"mcp-client-2025-11-20"`

  - `"dev-full-thinking-2025-05-14"`

  - `"interleaved-thinking-2025-05-14"`

  - `"code-execution-2025-05-22"`

  - `"context-1m-2025-08-07"`

  - `"context-management-2025-06-27"`

  - `"model-context-window-exceeded-2025-08-26"`

  - `"fast-mode-2026-02-01"`

  - `"output-300k-2026-03-24"`

  - `"user-profiles-2026-03-24"`

  - `"user-profiles-2026-08-18"`

  - `"user-profiles-2026-09-04"`

  - `"advisor-tool-2026-03-01"`

  - `"managed-agents-2026-04-01"`

  - `"dreaming-2026-04-21"`

  - `"thinking-token-count-2026-05-13"`

  - `"server-side-fallback-2026-06-01"`

  - `"server-side-fallback-2026-07-01"`

  - `"fallback-credit-2026-06-01"`

  - `"fallback-credit-2026-07-01"`

  - `"agent-memory-2026-07-22"`

  - `"mid-conversation-tool-changes-2026-07-01"`

  - `"compact-2026-01-12"`

  - `"computer-use-2025-11-24"`

  - `"mcp-tunnels-2026-06-22"`

  - `"structured-outputs-2025-11-13"`

  - `"task-budgets-2026-03-13"`

  - `"thinking-display-updates-2026-08-18"`

  - `"mid-conversation-output-config-2026-07-01"`

  - `"thinking-binding-controls-2026-08-01"`

  - `"mid-conversation-system-clear-at-2026-08-21"`

  - `"compact-2026-09-04"`

  - `"inline-tools-2026-09-15"`

  - `"mcp-client-2026-09-15"`

  - `"ce-plugins-2026-09-01"`

  - `"spend-limit-reads-2026-09-26"`

  - `"telemetry-destinations-2026-08-11"`

  - `"webhooks-2026-10-07"`

  - `"admin-user-sign-out-2026-10-08"`

  - `"message-threads-2026-08-12"`

  - `"analytics-usage-cost-2026-08-24"`

  - `"experimental-claude-tag-2026-10-21"`

  - `"admin-ip-allowlist-2026-10-22"`

  - `"ce-claude-code-managed-settings-2026-10-06"`

  - `"ce-connectors-2026-09-16"`

  - `"ce-project-tags-2026-10-09"`

  - `"efs-2026-10-01"`

  - `"google-managed-data-controls-2026-09-01"`

  - `"mcp-client-2026-11-21"`

  - `"platform-efs-attestation-2026-11-05"`

  - `"resumption-2026-10-08"`

  - `"thinking-display-titles-2026-12-01"`

  - `"user-profiles-billing-2026-10-01"`

- `"anthropic-workspace-id": optional string`

  Optional header to select the Workspace for this request. The value is a Workspace ID (for example, `wrkspc_011CZkZaBF1tNoB5wlCeusgy`).

  Only needed for credentials that can act on more than one Workspace. A credential that belongs to a specific Workspace may omit it; if sent, it must match that Workspace.

## Returns

- `BetaDeletedUserProfile object`

  - `type: "user_profile_deleted"`

    Object type. Always `user_profile_deleted`.

  - `user_profile_id: string`

    Identifier of the deleted user profile, prefixed `uprof_`.

  - `id: string`

    **Deprecated**: Use `user_profile_id` instead; `id` always has the same value.

    Identifier of the deleted user profile, prefixed `uprof_`.

## Example

```bash
curl https://api.anthropic.com/v1/user_profiles/$USER_PROFILE_ID \
    -X DELETE \
    -H 'anthropic-version: 2026-10-21' \
    -H "Authorization: Bearer $ANTHROPIC_API_KEY"
```

### Response (200)

```json
{
  "id": "uprof_011CZkZCu8hGbp5mYRQgUmz9",
  "type": "user_profile_deleted",
  "user_profile_id": "uprof_011CZkZCu8hGbp5mYRQgUmz9"
}
```

## Example (Claude Platform on AWS)

```bash
curl https://aws-external-anthropic.$AWS_REGION.api.aws/v1/user_profiles/$USER_PROFILE_ID \
    -X DELETE \
    -H 'anthropic-version: 2026-10-21' \
    --aws-sigv4 "aws:amz:$AWS_REGION:aws-external-anthropic" \
    --user "$AWS_ACCESS_KEY_ID:$AWS_SECRET_ACCESS_KEY" \
    -H "x-amz-security-token: $AWS_SESSION_TOKEN" \
    -H "anthropic-workspace-id: $ANTHROPIC_AWS_WORKSPACE_ID"
```

## Example (Google Cloud, Anthropic managed)

```bash
curl https://claude.googleapis.com/v1/projects/$ANTHROPIC_GOOGLE_CLOUD_PROJECT/locations/global/claudeOrganization/invoke/v1/user_profiles/$USER_PROFILE_ID \
    -X DELETE \
    -H 'anthropic-version: 2026-10-21' \
    -H "Authorization: Bearer $(gcloud auth application-default print-access-token)"
```