---
title: Delete Workspace Member
url: https://platform.claude.com/docs/en/api/beta/organization/workspaces/members/remove
---

# Delete Workspace Member

**DELETE** `/v1/organizations/workspaces/{workspace_id}/members/{user_id}`

Delete Workspace Member

## Path parameters

- `workspace_id: string`

  ID of the Workspace.

- `user_id: string`

  ID of the User.

## Headers

- `"anthropic-version": optional string`

  The version of the Claude API you want to use.

  Read more about versioning and our version history [here](https://platform.claude.com/docs/en/api/versioning?sdk=http).

## Returns

- `type: "workspace_member_deleted"`

  Deleted object type.

  For Workspace Members, this is always `"workspace_member_deleted"`.

  default: workspace_member_deleted

- `user_id: string`

  ID of the User.

- `workspace_id: string`

  ID of the Workspace.

## Errors

Any method can also return the general [HTTP errors](https://platform.claude.com/docs/en/api/errors?sdk=http).

Each code below is the value of `error.details.error_code` in the response body.

- `sandbox_egress_restricted` (HTTP status 403)

  The request came from a Claude sandbox with restricted network access, which is not allowed to make this request. Send it from outside the sandbox, or from a sandbox with unrestricted network access.

## Example

```bash
curl https://api.anthropic.com/v1/organizations/workspaces/$WORKSPACE_ID/members/$USER_ID \
    -X DELETE \
    -H 'anthropic-version: 2026-10-21' \
    -H "Authorization: Bearer $ANTHROPIC_API_KEY"
```

### Response (200)

```json
{
  "type": "workspace_member_deleted",
  "user_id": "user_01WxYzAbCdEfGhJkMnPqRsTu",
  "workspace_id": "wrkspc_01AbCdEfGhJkLmNpQrStUvWx"
}
```