---
title: Deny Connector Request
url: https://platform.claude.com/docs/en/api/beta/organization/connector_requests/deny
---

# Deny Connector Request

**POST** `/v1/organizations/connector_requests/{directory_connector_id}/deny`

Deny the organization's Connector Request for one directory connector: every member
waiting on it is denied, and with `block` the connector is also blocked, so that
members can no longer ask for it.

The denial uses this key as `resolved_by` and one new `resolution_id`. Members are not
emailed, and claude.ai shows them the outcome. The call is also accepted as a retry
while the Connector Request is `denied`, and then sets the block if `block` is true
and no block is set yet. While the Connector Request is `approved`, the call returns a `400`
with error code `connector_request_approved`. Set a Connector Request Block instead if
members should not be able to ask for the connector again.

Denying is done in steps that each take effect on their own. A `503` means the call may
have stopped part of the way: members it denied stay denied, and repeating the call
finishes it. A `503` with error code `block_not_recorded` means that the members were
denied but the block was not recorded. Repeat the call to finish.

**Accepted credentials:** an Admin API key with the `write:connector_requests` scope.

Every request must include the beta header `anthropic-beta: ce-connectors-2026-09-16`. A request without it returns `404`, exactly as if the endpoint did not exist. The Connectors API is in beta and is available to Claude Enterprise organizations only. It is not available to Claude Platform (Claude Console) organizations, or to organizations with HIPAA readiness enabled.

## Path parameters

- `directory_connector_id: string`

  ID of the connector's listing in the connector directory (prefixed `mcpd_`), the same ID as `directory_connector.id` on Connector Requests and Connector Request Blocks.

## Headers

- `"anthropic-beta": array of AnthropicBeta`

  This endpoint is in beta: requests must send `ce-connectors-2026-09-16` in this header.

  - `string`

  - `"computer-use-2024-10-22"`

  - `"computer-use-2025-01-24"`

  - `"output-128k-2025-02-19"`

  - `"mcp-client-2025-04-04"`

  - `"mcp-client-2025-11-20"`

  - `"dev-full-thinking-2025-05-14"`

  - `"interleaved-thinking-2025-05-14"`

  - `"code-execution-2025-05-22"`

  - `"context-1m-2025-08-07"`

  - `"context-management-2025-06-27"`

  - `"model-context-window-exceeded-2025-08-26"`

  - `"fast-mode-2026-02-01"`

  - `"output-300k-2026-03-24"`

  - `"user-profiles-2026-03-24"`

  - `"user-profiles-2026-08-18"`

  - `"user-profiles-2026-09-04"`

  - `"advisor-tool-2026-03-01"`

  - `"managed-agents-2026-04-01"`

  - `"dreaming-2026-04-21"`

  - `"thinking-token-count-2026-05-13"`

  - `"server-side-fallback-2026-06-01"`

  - `"server-side-fallback-2026-07-01"`

  - `"fallback-credit-2026-06-01"`

  - `"fallback-credit-2026-07-01"`

  - `"agent-memory-2026-07-22"`

  - `"mid-conversation-tool-changes-2026-07-01"`

  - `"compact-2026-01-12"`

  - `"computer-use-2025-11-24"`

  - `"mcp-tunnels-2026-06-22"`

  - `"structured-outputs-2025-11-13"`

  - `"task-budgets-2026-03-13"`

  - `"thinking-display-updates-2026-08-18"`

  - `"mid-conversation-output-config-2026-07-01"`

  - `"thinking-binding-controls-2026-08-01"`

  - `"mid-conversation-system-clear-at-2026-08-21"`

  - `"compact-2026-09-04"`

  - `"inline-tools-2026-09-15"`

  - `"mcp-client-2026-09-15"`

  - `"ce-plugins-2026-09-01"`

  - `"spend-limit-reads-2026-09-26"`

  - `"telemetry-destinations-2026-08-11"`

  - `"webhooks-2026-10-07"`

  - `"admin-user-sign-out-2026-10-08"`

  - `"message-threads-2026-08-12"`

  - `"analytics-usage-cost-2026-08-24"`

  - `"experimental-claude-tag-2026-10-21"`

  - `"admin-ip-allowlist-2026-10-22"`

  - `"ce-claude-code-managed-settings-2026-10-06"`

  - `"ce-connectors-2026-09-16"`

  - `"ce-project-tags-2026-10-09"`

  - `"efs-2026-10-01"`

  - `"google-managed-data-controls-2026-09-01"`

  - `"mcp-client-2026-11-21"`

  - `"platform-efs-attestation-2026-11-05"`

  - `"resumption-2026-10-08"`

  - `"thinking-display-titles-2026-12-01"`

  - `"user-profiles-billing-2026-10-01"`

## Body parameters

- `block: optional boolean`

  Also set a Connector Request Block on the connector, so that members can no longer ask for it. Defaults to `false`.

## Returns

- `BetaConnectorRequest object`

  The requests the organization's current members made for one directory connector,
  gathered into one object. It has no ID of its own and is addressed by
  `directory_connector.id`.

  - `type: "connector_request"`

    Object type. Always `connector_request`.

    default: connector_request

  - `blocked: boolean`

    Whether a Connector Request Block is set on the connector, so that members cannot ask for it.

  - `connector_id: string or null`

    ID of the organization's Connector for this listing (prefixed `mcpsrv_`), however it was added. null while the organization has none, including after it removed one.

  - `created_at: string`

    RFC 3339 datetime string: when the earliest of its current requesters asked.

    format: date-time

  - `directory_connector: BetaDirectoryConnector`

    The directory connector the members asked for.

    - `type: "directory_connector"`

      Object type. Always `directory_connector`.

      default: directory_connector

    - `id: string`

      Tagged ID of the directory listing (`mcpd_` prefix). The same for every organization; distinct from the `mcpsrv_` ID an organization's enabled connector has.

    - `description: string or null`

      The listing's one-line description; null when the listing gives none, or once delisted.

    - `directory_url: string or null`

      The listing's page in the connector directory on claude.ai; null when the listing has no page yet, or once delisted.

    - `name: string or null`

      The listing's display name as members see it; when the directory no longer lists the connector, the name it last gave it, or null.

    - `url: string or null`

      The origin (scheme://host[:port]) of the server's URL, never its path or query; null when the listing has no fixed URL (none, or one chosen at enable time), or once delisted.

  - `latest_requested_at: string`

    RFC 3339 datetime string: when a member most recently asked.

    format: date-time

  - `resolution_id: string or null`

    Identifies the decision that `status` reports (prefixed `rsln_`); the same on every requester that decision answered. null while `pending`, or when that decision was made before decisions had identifiers.

  - `resolved_at: string or null`

    RFC 3339 datetime string: when the decision that `status` reports was made; null while `pending`.

    format: date-time

  - `resolved_by: BetaConnectorRequestResolvedBy or null`

    Who made the decision that `status` reports: an `api_actor` for an Admin API key, named even after the key is deleted, or a `user_actor` for an owner in claude.ai. null while `pending`, when the deciding owner has left the organization or deleted their account, or when Anthropic enabled the connector.

    - `BetaConnectorUserActor object`

      A member of the organization, by identity only: their user ID, name and
      email address.

      - `type: "user_actor"`

        Actor type. Always `user_actor`.

        default: user_actor

      - `email_address: string or null`

        The member's email address; null if the account was deleted.

      - `name: string or null`

        The member's full name; null if not set or the account was deleted.

      - `user_id: string`

        Tagged ID of the user (`user_` prefix).

    - `BetaConnectorAPIActor object`

      The Admin API key that acted, identified by its ID.

      - `type: "api_actor"`

        Actor type. Always `api_actor`.

        default: api_actor

      - `api_key_id: string`

        Tagged ID of the API key (`apikey_` prefix).

  - `status: BetaConnectorRequestStatus`

    `pending` while any member is waiting for a decision; otherwise the most recent decision, `approved` or `denied`, whether made through this API or in claude.ai. It reports the requests, not whether the connector is enabled now.

    - `"approved"`

    - `"denied"`

    - `"pending"`

## Errors

Any method can also return the general [HTTP errors](https://platform.claude.com/docs/en/api/errors?sdk=http).

Each code below is the value of `error.details.error_code` in the response body.

- `connector_request_approved` (HTTP status 400)

  The Connector Request is already approved and no member is waiting on it, so it cannot be denied. Set a Connector Request Block if members should not be able to ask for the connector again.

- `too_many_connector_requests` (HTTP status 400)

  There are more connector requests than this endpoint can read in one call, and retrying will not help. The message says which filter, if any, narrows the call.

- `sandbox_egress_restricted` (HTTP status 403)

  The request came from a Claude sandbox with restricted network access, which is not allowed to make this request. Send it from outside the sandbox, or from a sandbox with unrestricted network access.

- `block_not_recorded` (HTTP status 503)

  The members waiting on the connector were denied, but the Connector Request Block could not be recorded. Repeat the request to finish.

## Example

```bash
curl https://api.anthropic.com/v1/organizations/connector_requests/$DIRECTORY_CONNECTOR_ID/deny \
    -X POST \
    -H 'anthropic-version: 2026-10-21' \
    -H 'anthropic-beta: ce-connectors-2026-09-16' \
    -H "Authorization: Bearer $ANTHROPIC_API_KEY"
```

### Response (200)

```json
{
  "blocked": true,
  "connector_id": "connector_id",
  "created_at": "2019-12-27T18:11:19.117Z",
  "directory_connector": {
    "id": "id",
    "description": "description",
    "directory_url": "directory_url",
    "name": "name",
    "type": "directory_connector",
    "url": "url"
  },
  "latest_requested_at": "2019-12-27T18:11:19.117Z",
  "resolution_id": "resolution_id",
  "resolved_at": "2019-12-27T18:11:19.117Z",
  "resolved_by": {
    "email_address": "email_address",
    "name": "name",
    "type": "user_actor",
    "user_id": "user_id"
  },
  "status": "approved",
  "type": "connector_request"
}
```