---
title: Deny Spend Limit Increase Request
url: https://platform.claude.com/docs/en/api/beta/organization/spend_limits/increase_requests/deny
---

# Deny Spend Limit Increase Request

**POST** `/v1/organizations/spend_limit_increase_requests/{spend_limit_increase_request_id}/deny`

Deny a pending spend limit increase request.

Idempotent on `denied`; denying an already-`approved` request returns
400. Anthropic emails the requester unless `suppress_notification` is set.

## Path parameters

- `spend_limit_increase_request_id: string`

  ID of the spend limit increase request.

## Headers

- `"anthropic-version": optional string`

  The version of the Claude API you want to use.

  Read more about versioning and our version history [here](https://platform.claude.com/docs/en/api/versioning?sdk=http).

## Body parameters

- `suppress_notification: optional boolean`

## Returns

- `BetaSpendLimitIncreaseRequest object`

  - `type: "spend_limit_increase_request"`

    default: spend_limit_increase_request

  - `id: string`

  - `actor: BetaSpendLimitIncreaseRequestActor`

    Who submitted the increase request.

    - `BetaSpendLimitUserActor object`

      A user within the organization. `name` and `email_address` are
      null when the underlying account is unavailable or has been deleted;
      `deleted` is true only for deleted accounts.

      - `type: "user_actor"`

        Actor type. Always `user_actor`.

        default: user_actor

      - `deleted: boolean`

        True only when the underlying account has been deleted.

        default: false

      - `email_address: string or null`

        The user's email address. Null when the account is unavailable or has been deleted.

      - `name: string or null`

        The user's current display name. Null when the account is unavailable, has been deleted, or has no name set.

      - `user_id: string`

        Tagged ID of the user.

    - `BetaSpendLimitScopedAPIKeyActor object`

      A scoped Admin API key acting on behalf of the organization.

      - `type: "scoped_api_key_actor"`

        default: scoped_api_key_actor

      - `scoped_api_key_id: string`

  - `created_at: string`

    format: date-time

  - `period: BetaSpendLimitPeriod`

    - `"daily"`

    - `"monthly"`

    - `"weekly"`

  - `resolution: BetaSpendLimitIncreaseRequestResolution or null`

    How the request was resolved, or `null` while it is pending.

    - `BetaSpendLimitIncreaseRequestDecisionResolution object`

      The request was resolved in some way other than automatic approval: an
      approve or deny call to this API, an admin's action in claude.ai, or an
      action by Anthropic.

      - `type: "decision"`

        Always `decision` for this variant.

        default: decision

    - `BetaSpendLimitIncreaseRequestAutoApprovalResolution object`

      The request was approved automatically under the organization's
      auto-approval setting. The member's per-user limit for the request's
      `period` was raised by a fixed amount for the rest of that period. While
      the raise is in place, that limit's `auto_raise` field says when it
      expires.

      - `type: "auto_approval"`

        Always `auto_approval` for this variant.

        default: auto_approval

      - `amount: string`

        The per-user limit the approval set, as a non-negative integer decimal string in the minor unit of `currency`.

      - `currency: string`

        ISO 4217 code of the currency of `amount` and `increase_amount`.

      - `increase_amount: string`

        What the approval added to the limit that stopped the member, as a non-negative integer decimal string in the minor unit of `currency`.

  - `resolved_at: string or null`

    format: date-time

  - `resolved_by: BetaSpendLimitIncreaseRequestResolvedBy or null`

    Who approved or denied the increase request.

    - `BetaSpendLimitUserActor object`

      A user within the organization. `name` and `email_address` are
      null when the underlying account is unavailable or has been deleted;
      `deleted` is true only for deleted accounts.

    - `BetaSpendLimitScopedAPIKeyActor object`

      A scoped Admin API key acting on behalf of the organization.

  - `spend_summary: BetaSpendSummary or null`

    Per-member effective-limit report row (`GET /spend_limits/effective`).

    - `actor: BetaSpendLimitUserActor or BetaSpendLimitScopedAPIKeyActor`

      - `BetaSpendLimitUserActor object`

        A user within the organization. `name` and `email_address` are
        null when the underlying account is unavailable or has been deleted;
        `deleted` is true only for deleted accounts.

      - `BetaSpendLimitScopedAPIKeyActor object`

        A scoped Admin API key acting on behalf of the organization.

    - `amount: string or null`

      Effective limit amount as a non-negative integer decimal string in the minor unit of `currency` (cents for USD). `null` means no limit applies for this row's `period` — each period resolves independently, so another period may still cap this member.

    - `auto_raise: BetaSpendLimitAutoRaise or null`

      The `auto_raise` of the limit that `spend_limit_id` identifies: `null` unless `source` is the member's own per-user limit (type `user`) and that limit has an automatic raise.

      - `expires_at: string`

        RFC 3339 datetime at which the raise expires: the start of the limit's next period. The limit keeps the raised amount until Anthropic reverts it some time later, so this can be in the past.

        format: date-time

      - `reverts_to: BetaSpendLimitAutoRaiseRevertsTo`

        What the revert does: restore the member's earlier per-user amount, or remove this limit so an inherited one applies again.

        - `BetaSpendLimitAutoRaiseRevertsToAmount object`

          The member had a per-user limit before the raise. The revert restores
          this amount.

          - `type: "amount"`

            Always `amount` for this variant.

            default: amount

          - `amount: string`

            The per-user limit the member had before the raise, as a non-negative integer decimal string in the minor unit of the limit's `currency`.

        - `BetaSpendLimitAutoRaiseRevertsToInherited object`

          The member had no per-user limit for this period before the raise. The
          revert removes this limit, and any inherited limit applies again.

          - `type: "inherited"`

            Always `inherited` for this variant.

            default: inherited

      - `spend_limit_increase_request_id: string`

        Tagged ID (`slir_...`) of the spend-limit increase request whose automatic approval set this limit.

    - `currency: string`

      ISO 4217 code of the organization's billing currency; the unit for `amount` and `period_to_date_spend`.

    - `period: BetaSpendLimitPeriod`

      Period this row's effective limit and spend are reported for.

    - `period_to_date_spend: string`

      The member's spend so far in the current period, as a non-negative decimal string in the minor unit of `currency` (cents for USD). May carry fractional minor units up to three decimal places (e.g. `"12050.5"`) — metered usage is not rounded to whole cents. Reads as `"0"` when the spend reading is temporarily unavailable.

    - `scope: BetaSpendLimitUserScope or BetaSpendLimitSeatTierScope or BetaSpendLimitRBACGroupScope or 4 more`

      - `BetaSpendLimitUserScope object`

        Scope selecting a single member of the organization.

        - `type: "user"`

          Scope type. Always `user` for this scope.

          default: user

        - `user_id: string`

          Tagged ID of the member the spend limit applies to.

      - `BetaSpendLimitSeatTierScope object`

        - `type: "seat_tier"`

          default: seat_tier

        - `seat_tier: string`

      - `BetaSpendLimitRBACGroupScope object`

        - `type: "rbac_group"`

          default: rbac_group

        - `rbac_group_id: string`

      - `BetaSpendLimitOrganizationServiceScope object`

        - `type: "organization_service"`

          default: organization_service

        - `service: string`

      - `BetaSpendLimitOrganizationScope object`

        - `type: "organization"`

          default: organization

      - `BetaSpendLimitWorkspaceScope object`

        Scope selecting one workspace of a Claude Console organization.

        - `type: "workspace"`

          Scope type. Always `workspace` for this scope.

          default: workspace

        - `workspace_id: string`

          Tagged ID of the workspace the spend limit applies to.

      - `BetaSpendLimitUsageTierScope object`

        Scope of the monthly spend cap Anthropic sets for a Claude Console
        organization from its usage tier, or a higher cap Anthropic granted the
        organization. Read-only; its `created_at` and `updated_at` are the
        organization's creation time, so `amount` can change while `updated_at` stays
        the same.

        - `type: "usage_tier"`

          Scope type. Always `usage_tier` for this scope.

          default: usage_tier

    - `source: BetaSpendLimitUserScope or BetaSpendLimitSeatTierScope or BetaSpendLimitRBACGroupScope or 4 more`

      - `BetaSpendLimitUserScope object`

        Scope selecting a single member of the organization.

      - `BetaSpendLimitSeatTierScope object`

      - `BetaSpendLimitRBACGroupScope object`

      - `BetaSpendLimitOrganizationServiceScope object`

      - `BetaSpendLimitOrganizationScope object`

      - `BetaSpendLimitWorkspaceScope object`

        Scope selecting one workspace of a Claude Console organization.

      - `BetaSpendLimitUsageTierScope object`

        Scope of the monthly spend cap Anthropic sets for a Claude Console
        organization from its usage tier, or a higher cap Anthropic granted the
        organization. Read-only; its `created_at` and `updated_at` are the
        organization's creation time, so `amount` can change while `updated_at` stays
        the same.

    - `spend_limit_id: string`

  - `status: BetaSpendLimitIncreaseRequestStatus`

    - `"approved"`

    - `"denied"`

    - `"pending"`

## Errors

Any method can also return the general [HTTP errors](https://platform.claude.com/docs/en/api/errors?sdk=http).

Each code below is the value of `error.details.error_code` in the response body.

- `sandbox_egress_restricted` (HTTP status 403)

  The request came from a Claude sandbox with restricted network access, which is not allowed to make this request. Send it from outside the sandbox, or from a sandbox with unrestricted network access.

## Example

```bash
curl https://api.anthropic.com/v1/organizations/spend_limit_increase_requests/$SPEND_LIMIT_INCREASE_REQUEST_ID/deny \
    -H 'Content-Type: application/json' \
    -H 'anthropic-version: 2026-10-21' \
    -H "Authorization: Bearer $ANTHROPIC_API_KEY" \
    -d '{}'
```

### Response (200)

```json
{
  "id": "id",
  "actor": {
    "deleted": true,
    "email_address": "email_address",
    "name": "name",
    "type": "user_actor",
    "user_id": "user_01WxYzAbCdEfGhJkMnPqRsTu"
  },
  "created_at": "2019-12-27T18:11:19.117Z",
  "period": "daily",
  "resolution": {
    "type": "decision"
  },
  "resolved_at": "2019-12-27T18:11:19.117Z",
  "resolved_by": {
    "deleted": true,
    "email_address": "email_address",
    "name": "name",
    "type": "user_actor",
    "user_id": "user_01WxYzAbCdEfGhJkMnPqRsTu"
  },
  "spend_summary": {
    "actor": {
      "deleted": true,
      "email_address": "email_address",
      "name": "name",
      "type": "user_actor",
      "user_id": "user_01WxYzAbCdEfGhJkMnPqRsTu"
    },
    "amount": "50000",
    "auto_raise": {
      "expires_at": "2019-12-27T18:11:19.117Z",
      "reverts_to": {
        "amount": "50000",
        "type": "amount"
      },
      "spend_limit_increase_request_id": "spend_limit_increase_request_id"
    },
    "currency": "USD",
    "period": "daily",
    "period_to_date_spend": "12050.5",
    "scope": {
      "type": "user",
      "user_id": "user_01WxYzAbCdEfGhJkMnPqRsTu"
    },
    "source": {
      "type": "user",
      "user_id": "user_01WxYzAbCdEfGhJkMnPqRsTu"
    },
    "spend_limit_id": "spend_limit_id"
  },
  "status": "approved",
  "type": "spend_limit_increase_request"
}
```