---
title: Deployment Runs
url: https://platform.claude.com/docs/en/api/beta/deployment_runs
---

# Deployment Runs

## List Deployment Runs

**GET** `/v1/deployment_runs`

List Deployment Runs

### Query parameters

- `"created_at[gt]": optional string`

  Return runs created strictly after this time (exclusive).

  format: date-time

- `"created_at[gte]": optional string`

  Return runs created at or after this time (inclusive).

  format: date-time

- `"created_at[lt]": optional string`

  Return runs created strictly before this time (exclusive).

  format: date-time

- `"created_at[lte]": optional string`

  Return runs created at or before this time (inclusive).

  format: date-time

- `deployment_id: optional string`

  Filter to a specific deployment. Omit to list across all deployments in the workspace. Filtering by a non-existent `deployment_id` returns 200 with empty data.

- `has_error: optional boolean`

  Filter: true for runs with non-null `error`, false for runs with non-null `session_id`. Omit for all.

- `limit: optional number`

  Maximum results per page. Default 20, maximum 1000.

  format: int32, maximum: 1000

- `page: optional string`

  Opaque pagination cursor. Pass `next_page` from the previous response. Invalid or expired cursors return 400.

- `trigger_type: optional BetaManagedAgentsTriggerType`

  Filter runs by what triggered them. Omit to return all runs.

  - `"schedule"`

    The run was fired by the deployment's cron schedule.

  - `"manual"`

    The run was started manually by creating a session directly against the deployment.

### Headers

- `"anthropic-version": optional string`

  The version of the Claude API you want to use.

  Read more about versioning and our version history [here](https://platform.claude.com/docs/en/api/versioning?sdk=http).

- `"anthropic-beta": optional array of AnthropicBeta`

  This endpoint is in beta: requests must send `managed-agents-2026-04-01` in this header.

  - `string`

  - `"computer-use-2024-10-22"`

  - `"computer-use-2025-01-24"`

  - `"output-128k-2025-02-19"`

  - `"mcp-client-2025-04-04"`

  - `"mcp-client-2025-11-20"`

  - `"dev-full-thinking-2025-05-14"`

  - `"interleaved-thinking-2025-05-14"`

  - `"code-execution-2025-05-22"`

  - `"context-1m-2025-08-07"`

  - `"context-management-2025-06-27"`

  - `"model-context-window-exceeded-2025-08-26"`

  - `"fast-mode-2026-02-01"`

  - `"output-300k-2026-03-24"`

  - `"user-profiles-2026-03-24"`

  - `"user-profiles-2026-08-18"`

  - `"user-profiles-2026-09-04"`

  - `"advisor-tool-2026-03-01"`

  - `"managed-agents-2026-04-01"`

  - `"dreaming-2026-04-21"`

  - `"thinking-token-count-2026-05-13"`

  - `"server-side-fallback-2026-06-01"`

  - `"server-side-fallback-2026-07-01"`

  - `"fallback-credit-2026-06-01"`

  - `"fallback-credit-2026-07-01"`

  - `"agent-memory-2026-07-22"`

  - `"mid-conversation-tool-changes-2026-07-01"`

  - `"compact-2026-01-12"`

  - `"computer-use-2025-11-24"`

  - `"mcp-tunnels-2026-06-22"`

  - `"structured-outputs-2025-11-13"`

  - `"task-budgets-2026-03-13"`

  - `"thinking-display-updates-2026-08-18"`

  - `"mid-conversation-output-config-2026-07-01"`

  - `"thinking-binding-controls-2026-08-01"`

  - `"mid-conversation-system-clear-at-2026-08-21"`

  - `"compact-2026-09-04"`

  - `"inline-tools-2026-09-15"`

  - `"mcp-client-2026-09-15"`

  - `"ce-plugins-2026-09-01"`

  - `"spend-limit-reads-2026-09-26"`

  - `"telemetry-destinations-2026-08-11"`

  - `"webhooks-2026-10-07"`

  - `"admin-user-sign-out-2026-10-08"`

  - `"message-threads-2026-08-12"`

  - `"analytics-usage-cost-2026-08-24"`

  - `"experimental-claude-tag-2026-10-21"`

  - `"admin-ip-allowlist-2026-10-22"`

  - `"ce-claude-code-managed-settings-2026-10-06"`

  - `"ce-connectors-2026-09-16"`

  - `"ce-project-tags-2026-10-09"`

  - `"efs-2026-10-01"`

  - `"google-managed-data-controls-2026-09-01"`

  - `"mcp-client-2026-11-21"`

  - `"platform-efs-attestation-2026-11-05"`

  - `"resumption-2026-10-08"`

  - `"thinking-display-titles-2026-12-01"`

  - `"user-profiles-billing-2026-10-01"`

- `"anthropic-workspace-id": optional string`

  Optional header to select the Workspace for this request. The value is a Workspace ID (for example, `wrkspc_011CZkZaBF1tNoB5wlCeusgy`).

  Only needed for credentials that can act on more than one Workspace. A credential that belongs to a specific Workspace may omit it; if sent, it must match that Workspace.

### Returns

- `data: array of BetaManagedAgentsDeploymentRun`

  List of deployment runs.

  - `type: "deployment_run"`

  - `id: string`

    Unique identifier for this run (`drun_...`).

  - `agent: BetaManagedAgentsAgentReference`

    Snapshot of the agent at fire time. Always fully resolved — deployments pin agent + version.

    - `type: "agent"`

    - `id: string`

    - `version: number`

      format: int32

  - `created_at: string`

    Time this run record was persisted.

    format: date-time

  - `deployment_id: string`

    ID of the deployment that produced this run.

  - `error: BetaManagedAgentsEnvironmentArchivedRunErrorObject or BetaManagedAgentsAgentArchivedRunErrorObject or BetaManagedAgentsEnvironmentNotFoundRunErrorObject or 13 more or null`

    Populated on creation failure. Null on success. Exactly one of `session_id` or `error` is non-null.

    - `BetaManagedAgentsEnvironmentArchivedRunErrorObject object`

      The deployment's environment was archived.

      - `type: "environment_archived_error"`

      - `message: string`

        Human-readable error description.

    - `BetaManagedAgentsAgentArchivedRunErrorObject object`

      The deployment's agent was archived.

      - `type: "agent_archived_error"`

      - `message: string`

        Human-readable error description.

    - `BetaManagedAgentsEnvironmentNotFoundRunErrorObject object`

      The deployment's environment no longer exists.

      - `type: "environment_not_found_error"`

      - `message: string`

        Human-readable error description.

    - `BetaManagedAgentsVaultNotFoundRunErrorObject object`

      A vault referenced by the deployment no longer exists.

      - `type: "vault_not_found_error"`

      - `message: string`

        Human-readable error description.

    - `BetaManagedAgentsVaultArchivedRunErrorObject object`

      A vault referenced by the deployment is archived.

      - `type: "vault_archived_error"`

      - `message: string`

        Human-readable error description.

    - `BetaManagedAgentsFileNotFoundRunErrorObject object`

      A file resource referenced by the deployment no longer exists.

      - `type: "file_not_found_error"`

      - `message: string`

        Human-readable error description.

    - `BetaManagedAgentsMemoryStoreArchivedRunErrorObject object`

      A memory store referenced by the deployment is archived.

      - `type: "memory_store_archived_error"`

      - `message: string`

        Human-readable error description.

    - `BetaManagedAgentsSkillNotFoundRunErrorObject object`

      A skill referenced by the deployment's agent no longer exists.

      - `type: "skill_not_found_error"`

      - `message: string`

        Human-readable error description.

    - `BetaManagedAgentsSessionResourceNotFoundRunErrorObject object`

      A referenced resource no longer exists and its kind was not reported.

      - `type: "session_resource_not_found_error"`

      - `message: string`

        Human-readable error description.

    - `BetaManagedAgentsWorkspaceArchivedRunErrorObject object`

      The deployment's workspace was archived.

      - `type: "workspace_archived_error"`

      - `message: string`

        Human-readable error description.

    - `BetaManagedAgentsOrganizationDisabledRunErrorObject object`

      The deployment's organization is disabled.

      - `type: "organization_disabled_error"`

      - `message: string`

        Human-readable error description.

    - `BetaManagedAgentsSessionRateLimitedRunErrorObject object`

      Session creation was rejected due to rate limiting. The schedule keeps firing; subsequent runs may succeed.

      - `type: "session_rate_limited_error"`

      - `message: string`

        Human-readable error description.

    - `BetaManagedAgentsSessionCreationRejectedRunErrorObject object`

      The session create request was rejected with a non-retryable validation error.

      - `type: "session_creation_rejected_error"`

      - `message: string`

        Human-readable error description.

    - `BetaManagedAgentsUnknownRunErrorObject object`

      An unknown or unexpected error caused the run to fail. A fallback variant; clients that do not recognize a new error type can match on message alone.

      - `type: "unknown_error"`

      - `message: string`

        Human-readable error description.

    - `BetaManagedAgentsSelfHostedResourcesUnsupportedRunErrorObject object`

      The deployment configures resources, but its environment is self-hosted and cannot mount them.

      - `type: "self_hosted_resources_unsupported_error"`

      - `message: string`

        Human-readable error description.

    - `BetaManagedAgentsMCPEgressBlockedRunErrorObject object`

      An MCP server host used by the deployment's agent is blocked by the environment's network policy.

      - `type: "mcp_egress_blocked_error"`

      - `message: string`

        Human-readable error description.

  - `session_id: string or null`

    Populated on success. Null on creation failure. Exactly one of `session_id` or `error` is non-null.

  - `trigger_context: BetaManagedAgentsTriggerContext`

    What triggered this run and trigger-specific metadata.

    - `BetaManagedAgentsScheduleTriggerContext object`

      The run was fired by the deployment's cron schedule.

      - `type: "schedule"`

      - `scheduled_at: string`

        The UTC instant at which the cron expression matched in the configured timezone, before jitter is applied. At most one run is recorded per (`deployment_id`, `scheduled_at`) pair.

        format: date-time

    - `BetaManagedAgentsManualTriggerContext object`

      The run was started manually by creating a session directly against the deployment.

      - `type: "manual"`

- `next_page: optional string or null`

  Opaque cursor for the next page. Null when no more results.

### Example

```bash
curl https://api.anthropic.com/v1/deployment_runs \
    -H 'anthropic-version: 2026-10-21' \
    -H 'anthropic-beta: managed-agents-2026-04-01' \
    -H "Authorization: Bearer $ANTHROPIC_API_KEY"
```

#### Response (200)

```json
{
  "data": [
    {
      "id": "id",
      "agent": {
        "id": "agent_011CZkYqphY8vELVzwCUpqiQ",
        "type": "agent",
        "version": 1
      },
      "created_at": "2019-12-27T18:11:19.117Z",
      "deployment_id": "deployment_id",
      "error": {
        "message": "message",
        "type": "environment_archived_error"
      },
      "session_id": "session_id",
      "trigger_context": {
        "scheduled_at": "2019-12-27T18:11:19.117Z",
        "type": "schedule"
      },
      "type": "deployment_run"
    }
  ],
  "next_page": "next_page"
}
```

### Example (Claude Platform on AWS)

```bash
curl https://aws-external-anthropic.$AWS_REGION.api.aws/v1/deployment_runs \
    -H 'anthropic-version: 2026-10-21' \
    -H 'anthropic-beta: managed-agents-2026-04-01' \
    --aws-sigv4 "aws:amz:$AWS_REGION:aws-external-anthropic" \
    --user "$AWS_ACCESS_KEY_ID:$AWS_SECRET_ACCESS_KEY" \
    -H "x-amz-security-token: $AWS_SESSION_TOKEN" \
    -H "anthropic-workspace-id: $ANTHROPIC_AWS_WORKSPACE_ID"
```

### Example (Google Cloud, Anthropic managed)

```bash
curl https://claude.googleapis.com/v1/projects/$ANTHROPIC_GOOGLE_CLOUD_PROJECT/locations/global/workspaces/$ANTHROPIC_GOOGLE_CLOUD_WORKSPACE_ID/invoke/v1/deployment_runs \
    -H 'anthropic-version: 2026-10-21' \
    -H 'anthropic-beta: managed-agents-2026-04-01' \
    -H "Authorization: Bearer $(gcloud auth application-default print-access-token)"
```

## Get Deployment Run

**GET** `/v1/deployment_runs/{deployment_run_id}`

Get Deployment Run

### Path parameters

- `deployment_run_id: string`

  Unique identifier of the deployment run.

### Headers

- `"anthropic-version": optional string`

  The version of the Claude API you want to use.

  Read more about versioning and our version history [here](https://platform.claude.com/docs/en/api/versioning?sdk=http).

- `"anthropic-beta": optional array of AnthropicBeta`

  This endpoint is in beta: requests must send `managed-agents-2026-04-01` in this header.

  - `string`

  - `"computer-use-2024-10-22"`

  - `"computer-use-2025-01-24"`

  - `"output-128k-2025-02-19"`

  - `"mcp-client-2025-04-04"`

  - `"mcp-client-2025-11-20"`

  - `"dev-full-thinking-2025-05-14"`

  - `"interleaved-thinking-2025-05-14"`

  - `"code-execution-2025-05-22"`

  - `"context-1m-2025-08-07"`

  - `"context-management-2025-06-27"`

  - `"model-context-window-exceeded-2025-08-26"`

  - `"fast-mode-2026-02-01"`

  - `"output-300k-2026-03-24"`

  - `"user-profiles-2026-03-24"`

  - `"user-profiles-2026-08-18"`

  - `"user-profiles-2026-09-04"`

  - `"advisor-tool-2026-03-01"`

  - `"managed-agents-2026-04-01"`

  - `"dreaming-2026-04-21"`

  - `"thinking-token-count-2026-05-13"`

  - `"server-side-fallback-2026-06-01"`

  - `"server-side-fallback-2026-07-01"`

  - `"fallback-credit-2026-06-01"`

  - `"fallback-credit-2026-07-01"`

  - `"agent-memory-2026-07-22"`

  - `"mid-conversation-tool-changes-2026-07-01"`

  - `"compact-2026-01-12"`

  - `"computer-use-2025-11-24"`

  - `"mcp-tunnels-2026-06-22"`

  - `"structured-outputs-2025-11-13"`

  - `"task-budgets-2026-03-13"`

  - `"thinking-display-updates-2026-08-18"`

  - `"mid-conversation-output-config-2026-07-01"`

  - `"thinking-binding-controls-2026-08-01"`

  - `"mid-conversation-system-clear-at-2026-08-21"`

  - `"compact-2026-09-04"`

  - `"inline-tools-2026-09-15"`

  - `"mcp-client-2026-09-15"`

  - `"ce-plugins-2026-09-01"`

  - `"spend-limit-reads-2026-09-26"`

  - `"telemetry-destinations-2026-08-11"`

  - `"webhooks-2026-10-07"`

  - `"admin-user-sign-out-2026-10-08"`

  - `"message-threads-2026-08-12"`

  - `"analytics-usage-cost-2026-08-24"`

  - `"experimental-claude-tag-2026-10-21"`

  - `"admin-ip-allowlist-2026-10-22"`

  - `"ce-claude-code-managed-settings-2026-10-06"`

  - `"ce-connectors-2026-09-16"`

  - `"ce-project-tags-2026-10-09"`

  - `"efs-2026-10-01"`

  - `"google-managed-data-controls-2026-09-01"`

  - `"mcp-client-2026-11-21"`

  - `"platform-efs-attestation-2026-11-05"`

  - `"resumption-2026-10-08"`

  - `"thinking-display-titles-2026-12-01"`

  - `"user-profiles-billing-2026-10-01"`

- `"anthropic-workspace-id": optional string`

  Optional header to select the Workspace for this request. The value is a Workspace ID (for example, `wrkspc_011CZkZaBF1tNoB5wlCeusgy`).

  Only needed for credentials that can act on more than one Workspace. A credential that belongs to a specific Workspace may omit it; if sent, it must match that Workspace.

### Returns

- `BetaManagedAgentsDeploymentRun object`

  A persistent, append-only record of a single deployment execution. Records session creation success or failure — no session lifecycle tracking.

  - `type: "deployment_run"`

  - `id: string`

    Unique identifier for this run (`drun_...`).

  - `agent: BetaManagedAgentsAgentReference`

    Snapshot of the agent at fire time. Always fully resolved — deployments pin agent + version.

    - `type: "agent"`

    - `id: string`

    - `version: number`

      format: int32

  - `created_at: string`

    Time this run record was persisted.

    format: date-time

  - `deployment_id: string`

    ID of the deployment that produced this run.

  - `error: BetaManagedAgentsEnvironmentArchivedRunErrorObject or BetaManagedAgentsAgentArchivedRunErrorObject or BetaManagedAgentsEnvironmentNotFoundRunErrorObject or 13 more or null`

    Populated on creation failure. Null on success. Exactly one of `session_id` or `error` is non-null.

    - `BetaManagedAgentsEnvironmentArchivedRunErrorObject object`

      The deployment's environment was archived.

      - `type: "environment_archived_error"`

      - `message: string`

        Human-readable error description.

    - `BetaManagedAgentsAgentArchivedRunErrorObject object`

      The deployment's agent was archived.

      - `type: "agent_archived_error"`

      - `message: string`

        Human-readable error description.

    - `BetaManagedAgentsEnvironmentNotFoundRunErrorObject object`

      The deployment's environment no longer exists.

      - `type: "environment_not_found_error"`

      - `message: string`

        Human-readable error description.

    - `BetaManagedAgentsVaultNotFoundRunErrorObject object`

      A vault referenced by the deployment no longer exists.

      - `type: "vault_not_found_error"`

      - `message: string`

        Human-readable error description.

    - `BetaManagedAgentsVaultArchivedRunErrorObject object`

      A vault referenced by the deployment is archived.

      - `type: "vault_archived_error"`

      - `message: string`

        Human-readable error description.

    - `BetaManagedAgentsFileNotFoundRunErrorObject object`

      A file resource referenced by the deployment no longer exists.

      - `type: "file_not_found_error"`

      - `message: string`

        Human-readable error description.

    - `BetaManagedAgentsMemoryStoreArchivedRunErrorObject object`

      A memory store referenced by the deployment is archived.

      - `type: "memory_store_archived_error"`

      - `message: string`

        Human-readable error description.

    - `BetaManagedAgentsSkillNotFoundRunErrorObject object`

      A skill referenced by the deployment's agent no longer exists.

      - `type: "skill_not_found_error"`

      - `message: string`

        Human-readable error description.

    - `BetaManagedAgentsSessionResourceNotFoundRunErrorObject object`

      A referenced resource no longer exists and its kind was not reported.

      - `type: "session_resource_not_found_error"`

      - `message: string`

        Human-readable error description.

    - `BetaManagedAgentsWorkspaceArchivedRunErrorObject object`

      The deployment's workspace was archived.

      - `type: "workspace_archived_error"`

      - `message: string`

        Human-readable error description.

    - `BetaManagedAgentsOrganizationDisabledRunErrorObject object`

      The deployment's organization is disabled.

      - `type: "organization_disabled_error"`

      - `message: string`

        Human-readable error description.

    - `BetaManagedAgentsSessionRateLimitedRunErrorObject object`

      Session creation was rejected due to rate limiting. The schedule keeps firing; subsequent runs may succeed.

      - `type: "session_rate_limited_error"`

      - `message: string`

        Human-readable error description.

    - `BetaManagedAgentsSessionCreationRejectedRunErrorObject object`

      The session create request was rejected with a non-retryable validation error.

      - `type: "session_creation_rejected_error"`

      - `message: string`

        Human-readable error description.

    - `BetaManagedAgentsUnknownRunErrorObject object`

      An unknown or unexpected error caused the run to fail. A fallback variant; clients that do not recognize a new error type can match on message alone.

      - `type: "unknown_error"`

      - `message: string`

        Human-readable error description.

    - `BetaManagedAgentsSelfHostedResourcesUnsupportedRunErrorObject object`

      The deployment configures resources, but its environment is self-hosted and cannot mount them.

      - `type: "self_hosted_resources_unsupported_error"`

      - `message: string`

        Human-readable error description.

    - `BetaManagedAgentsMCPEgressBlockedRunErrorObject object`

      An MCP server host used by the deployment's agent is blocked by the environment's network policy.

      - `type: "mcp_egress_blocked_error"`

      - `message: string`

        Human-readable error description.

  - `session_id: string or null`

    Populated on success. Null on creation failure. Exactly one of `session_id` or `error` is non-null.

  - `trigger_context: BetaManagedAgentsTriggerContext`

    What triggered this run and trigger-specific metadata.

    - `BetaManagedAgentsScheduleTriggerContext object`

      The run was fired by the deployment's cron schedule.

      - `type: "schedule"`

      - `scheduled_at: string`

        The UTC instant at which the cron expression matched in the configured timezone, before jitter is applied. At most one run is recorded per (`deployment_id`, `scheduled_at`) pair.

        format: date-time

    - `BetaManagedAgentsManualTriggerContext object`

      The run was started manually by creating a session directly against the deployment.

      - `type: "manual"`

### Example

```bash
curl https://api.anthropic.com/v1/deployment_runs/$DEPLOYMENT_RUN_ID \
    -H 'anthropic-version: 2026-10-21' \
    -H 'anthropic-beta: managed-agents-2026-04-01' \
    -H "Authorization: Bearer $ANTHROPIC_API_KEY"
```

#### Response (200)

```json
{
  "id": "id",
  "agent": {
    "id": "agent_011CZkYqphY8vELVzwCUpqiQ",
    "type": "agent",
    "version": 1
  },
  "created_at": "2019-12-27T18:11:19.117Z",
  "deployment_id": "deployment_id",
  "error": {
    "message": "message",
    "type": "environment_archived_error"
  },
  "session_id": "session_id",
  "trigger_context": {
    "scheduled_at": "2019-12-27T18:11:19.117Z",
    "type": "schedule"
  },
  "type": "deployment_run"
}
```

### Example (Claude Platform on AWS)

```bash
curl https://aws-external-anthropic.$AWS_REGION.api.aws/v1/deployment_runs/$DEPLOYMENT_RUN_ID \
    -H 'anthropic-version: 2026-10-21' \
    -H 'anthropic-beta: managed-agents-2026-04-01' \
    --aws-sigv4 "aws:amz:$AWS_REGION:aws-external-anthropic" \
    --user "$AWS_ACCESS_KEY_ID:$AWS_SECRET_ACCESS_KEY" \
    -H "x-amz-security-token: $AWS_SESSION_TOKEN" \
    -H "anthropic-workspace-id: $ANTHROPIC_AWS_WORKSPACE_ID"
```

### Example (Google Cloud, Anthropic managed)

```bash
curl https://claude.googleapis.com/v1/projects/$ANTHROPIC_GOOGLE_CLOUD_PROJECT/locations/global/workspaces/$ANTHROPIC_GOOGLE_CLOUD_WORKSPACE_ID/invoke/v1/deployment_runs/$DEPLOYMENT_RUN_ID \
    -H 'anthropic-version: 2026-10-21' \
    -H 'anthropic-beta: managed-agents-2026-04-01' \
    -H "Authorization: Bearer $(gcloud auth application-default print-access-token)"
```

## Domain types

### Beta Managed Agents Agent Archived Run Error Object

- `BetaManagedAgentsAgentArchivedRunErrorObject object`

  The deployment's agent was archived.

  - `type: "agent_archived_error"`

  - `message: string`

    Human-readable error description.

### Beta Managed Agents Deployment Run

- `BetaManagedAgentsDeploymentRun object`

  A persistent, append-only record of a single deployment execution. Records session creation success or failure — no session lifecycle tracking.

  - `type: "deployment_run"`

  - `id: string`

    Unique identifier for this run (`drun_...`).

  - `agent: BetaManagedAgentsAgentReference`

    Snapshot of the agent at fire time. Always fully resolved — deployments pin agent + version.

    - `type: "agent"`

    - `id: string`

    - `version: number`

      format: int32

  - `created_at: string`

    Time this run record was persisted.

    format: date-time

  - `deployment_id: string`

    ID of the deployment that produced this run.

  - `error: BetaManagedAgentsEnvironmentArchivedRunErrorObject or BetaManagedAgentsAgentArchivedRunErrorObject or BetaManagedAgentsEnvironmentNotFoundRunErrorObject or 13 more or null`

    Populated on creation failure. Null on success. Exactly one of `session_id` or `error` is non-null.

    - `BetaManagedAgentsEnvironmentArchivedRunErrorObject object`

      The deployment's environment was archived.

      - `type: "environment_archived_error"`

      - `message: string`

        Human-readable error description.

    - `BetaManagedAgentsAgentArchivedRunErrorObject object`

      The deployment's agent was archived.

      - `type: "agent_archived_error"`

      - `message: string`

        Human-readable error description.

    - `BetaManagedAgentsEnvironmentNotFoundRunErrorObject object`

      The deployment's environment no longer exists.

      - `type: "environment_not_found_error"`

      - `message: string`

        Human-readable error description.

    - `BetaManagedAgentsVaultNotFoundRunErrorObject object`

      A vault referenced by the deployment no longer exists.

      - `type: "vault_not_found_error"`

      - `message: string`

        Human-readable error description.

    - `BetaManagedAgentsVaultArchivedRunErrorObject object`

      A vault referenced by the deployment is archived.

      - `type: "vault_archived_error"`

      - `message: string`

        Human-readable error description.

    - `BetaManagedAgentsFileNotFoundRunErrorObject object`

      A file resource referenced by the deployment no longer exists.

      - `type: "file_not_found_error"`

      - `message: string`

        Human-readable error description.

    - `BetaManagedAgentsMemoryStoreArchivedRunErrorObject object`

      A memory store referenced by the deployment is archived.

      - `type: "memory_store_archived_error"`

      - `message: string`

        Human-readable error description.

    - `BetaManagedAgentsSkillNotFoundRunErrorObject object`

      A skill referenced by the deployment's agent no longer exists.

      - `type: "skill_not_found_error"`

      - `message: string`

        Human-readable error description.

    - `BetaManagedAgentsSessionResourceNotFoundRunErrorObject object`

      A referenced resource no longer exists and its kind was not reported.

      - `type: "session_resource_not_found_error"`

      - `message: string`

        Human-readable error description.

    - `BetaManagedAgentsWorkspaceArchivedRunErrorObject object`

      The deployment's workspace was archived.

      - `type: "workspace_archived_error"`

      - `message: string`

        Human-readable error description.

    - `BetaManagedAgentsOrganizationDisabledRunErrorObject object`

      The deployment's organization is disabled.

      - `type: "organization_disabled_error"`

      - `message: string`

        Human-readable error description.

    - `BetaManagedAgentsSessionRateLimitedRunErrorObject object`

      Session creation was rejected due to rate limiting. The schedule keeps firing; subsequent runs may succeed.

      - `type: "session_rate_limited_error"`

      - `message: string`

        Human-readable error description.

    - `BetaManagedAgentsSessionCreationRejectedRunErrorObject object`

      The session create request was rejected with a non-retryable validation error.

      - `type: "session_creation_rejected_error"`

      - `message: string`

        Human-readable error description.

    - `BetaManagedAgentsUnknownRunErrorObject object`

      An unknown or unexpected error caused the run to fail. A fallback variant; clients that do not recognize a new error type can match on message alone.

      - `type: "unknown_error"`

      - `message: string`

        Human-readable error description.

    - `BetaManagedAgentsSelfHostedResourcesUnsupportedRunErrorObject object`

      The deployment configures resources, but its environment is self-hosted and cannot mount them.

      - `type: "self_hosted_resources_unsupported_error"`

      - `message: string`

        Human-readable error description.

    - `BetaManagedAgentsMCPEgressBlockedRunErrorObject object`

      An MCP server host used by the deployment's agent is blocked by the environment's network policy.

      - `type: "mcp_egress_blocked_error"`

      - `message: string`

        Human-readable error description.

  - `session_id: string or null`

    Populated on success. Null on creation failure. Exactly one of `session_id` or `error` is non-null.

  - `trigger_context: BetaManagedAgentsTriggerContext`

    What triggered this run and trigger-specific metadata.

    - `BetaManagedAgentsScheduleTriggerContext object`

      The run was fired by the deployment's cron schedule.

      - `type: "schedule"`

      - `scheduled_at: string`

        The UTC instant at which the cron expression matched in the configured timezone, before jitter is applied. At most one run is recorded per (`deployment_id`, `scheduled_at`) pair.

        format: date-time

    - `BetaManagedAgentsManualTriggerContext object`

      The run was started manually by creating a session directly against the deployment.

      - `type: "manual"`

### Beta Managed Agents Environment Archived Run Error Object

- `BetaManagedAgentsEnvironmentArchivedRunErrorObject object`

  The deployment's environment was archived.

  - `type: "environment_archived_error"`

  - `message: string`

    Human-readable error description.

### Beta Managed Agents Environment Not Found Run Error Object

- `BetaManagedAgentsEnvironmentNotFoundRunErrorObject object`

  The deployment's environment no longer exists.

  - `type: "environment_not_found_error"`

  - `message: string`

    Human-readable error description.

### Beta Managed Agents File Not Found Run Error Object

- `BetaManagedAgentsFileNotFoundRunErrorObject object`

  A file resource referenced by the deployment no longer exists.

  - `type: "file_not_found_error"`

  - `message: string`

    Human-readable error description.

### Beta Managed Agents Manual Trigger Context

- `BetaManagedAgentsManualTriggerContext object`

  The run was started manually by creating a session directly against the deployment.

  - `type: "manual"`

### Beta Managed Agents MCP Egress Blocked Run Error Object

- `BetaManagedAgentsMCPEgressBlockedRunErrorObject object`

  An MCP server host used by the deployment's agent is blocked by the environment's network policy.

  - `type: "mcp_egress_blocked_error"`

  - `message: string`

    Human-readable error description.

### Beta Managed Agents Memory Store Archived Run Error Object

- `BetaManagedAgentsMemoryStoreArchivedRunErrorObject object`

  A memory store referenced by the deployment is archived.

  - `type: "memory_store_archived_error"`

  - `message: string`

    Human-readable error description.

### Beta Managed Agents Organization Disabled Run Error Object

- `BetaManagedAgentsOrganizationDisabledRunErrorObject object`

  The deployment's organization is disabled.

  - `type: "organization_disabled_error"`

  - `message: string`

    Human-readable error description.

### Beta Managed Agents Schedule Trigger Context

- `BetaManagedAgentsScheduleTriggerContext object`

  The run was fired by the deployment's cron schedule.

  - `type: "schedule"`

  - `scheduled_at: string`

    The UTC instant at which the cron expression matched in the configured timezone, before jitter is applied. At most one run is recorded per (`deployment_id`, `scheduled_at`) pair.

    format: date-time

### Beta Managed Agents Self Hosted Resources Unsupported Run Error Object

- `BetaManagedAgentsSelfHostedResourcesUnsupportedRunErrorObject object`

  The deployment configures resources, but its environment is self-hosted and cannot mount them.

  - `type: "self_hosted_resources_unsupported_error"`

  - `message: string`

    Human-readable error description.

### Beta Managed Agents Session Creation Rejected Run Error Object

- `BetaManagedAgentsSessionCreationRejectedRunErrorObject object`

  The session create request was rejected with a non-retryable validation error.

  - `type: "session_creation_rejected_error"`

  - `message: string`

    Human-readable error description.

### Beta Managed Agents Session Rate Limited Run Error Object

- `BetaManagedAgentsSessionRateLimitedRunErrorObject object`

  Session creation was rejected due to rate limiting. The schedule keeps firing; subsequent runs may succeed.

  - `type: "session_rate_limited_error"`

  - `message: string`

    Human-readable error description.

### Beta Managed Agents Session Resource Not Found Run Error Object

- `BetaManagedAgentsSessionResourceNotFoundRunErrorObject object`

  A referenced resource no longer exists and its kind was not reported.

  - `type: "session_resource_not_found_error"`

  - `message: string`

    Human-readable error description.

### Beta Managed Agents Skill Not Found Run Error Object

- `BetaManagedAgentsSkillNotFoundRunErrorObject object`

  A skill referenced by the deployment's agent no longer exists.

  - `type: "skill_not_found_error"`

  - `message: string`

    Human-readable error description.

### Beta Managed Agents Trigger Context

- `BetaManagedAgentsTriggerContext = BetaManagedAgentsScheduleTriggerContext or BetaManagedAgentsManualTriggerContext`

  Describes what triggered a deployment run, with trigger-specific metadata.

  - `BetaManagedAgentsScheduleTriggerContext object`

    The run was fired by the deployment's cron schedule.

    - `type: "schedule"`

    - `scheduled_at: string`

      The UTC instant at which the cron expression matched in the configured timezone, before jitter is applied. At most one run is recorded per (`deployment_id`, `scheduled_at`) pair.

      format: date-time

  - `BetaManagedAgentsManualTriggerContext object`

    The run was started manually by creating a session directly against the deployment.

    - `type: "manual"`

### Beta Managed Agents Trigger Type

- `BetaManagedAgentsTriggerType = "schedule" or "manual"`

  What triggered a deployment run.

  - `"schedule"`

    The run was fired by the deployment's cron schedule.

  - `"manual"`

    The run was started manually by creating a session directly against the deployment.

### Beta Managed Agents Unknown Run Error Object

- `BetaManagedAgentsUnknownRunErrorObject object`

  An unknown or unexpected error caused the run to fail. A fallback variant; clients that do not recognize a new error type can match on message alone.

  - `type: "unknown_error"`

  - `message: string`

    Human-readable error description.

### Beta Managed Agents Vault Archived Run Error Object

- `BetaManagedAgentsVaultArchivedRunErrorObject object`

  A vault referenced by the deployment is archived.

  - `type: "vault_archived_error"`

  - `message: string`

    Human-readable error description.

### Beta Managed Agents Vault Not Found Run Error Object

- `BetaManagedAgentsVaultNotFoundRunErrorObject object`

  A vault referenced by the deployment no longer exists.

  - `type: "vault_not_found_error"`

  - `message: string`

    Human-readable error description.

### Beta Managed Agents Workspace Archived Run Error Object

- `BetaManagedAgentsWorkspaceArchivedRunErrorObject object`

  The deployment's workspace was archived.

  - `type: "workspace_archived_error"`

  - `message: string`

    Human-readable error description.