---
title: Deployments
url: https://platform.claude.com/docs/en/api/beta/deployments
---

# Deployments

## Create Deployment

**POST** `/v1/deployments`

Create Deployment

### Headers

- `"anthropic-version": optional string`

  The version of the Claude API you want to use.

  Read more about versioning and our version history [here](https://platform.claude.com/docs/en/api/versioning?sdk=http).

- `"anthropic-beta": optional array of AnthropicBeta`

  This endpoint is in beta: requests must send `managed-agents-2026-04-01` in this header.

  - `string`

  - `"computer-use-2024-10-22"`

  - `"computer-use-2025-01-24"`

  - `"output-128k-2025-02-19"`

  - `"mcp-client-2025-04-04"`

  - `"mcp-client-2025-11-20"`

  - `"dev-full-thinking-2025-05-14"`

  - `"interleaved-thinking-2025-05-14"`

  - `"code-execution-2025-05-22"`

  - `"context-1m-2025-08-07"`

  - `"context-management-2025-06-27"`

  - `"model-context-window-exceeded-2025-08-26"`

  - `"fast-mode-2026-02-01"`

  - `"output-300k-2026-03-24"`

  - `"user-profiles-2026-03-24"`

  - `"user-profiles-2026-08-18"`

  - `"user-profiles-2026-09-04"`

  - `"advisor-tool-2026-03-01"`

  - `"managed-agents-2026-04-01"`

  - `"dreaming-2026-04-21"`

  - `"thinking-token-count-2026-05-13"`

  - `"server-side-fallback-2026-06-01"`

  - `"server-side-fallback-2026-07-01"`

  - `"fallback-credit-2026-06-01"`

  - `"fallback-credit-2026-07-01"`

  - `"agent-memory-2026-07-22"`

  - `"mid-conversation-tool-changes-2026-07-01"`

  - `"compact-2026-01-12"`

  - `"computer-use-2025-11-24"`

  - `"mcp-tunnels-2026-06-22"`

  - `"structured-outputs-2025-11-13"`

  - `"task-budgets-2026-03-13"`

  - `"thinking-display-updates-2026-08-18"`

  - `"mid-conversation-output-config-2026-07-01"`

  - `"thinking-binding-controls-2026-08-01"`

  - `"mid-conversation-system-clear-at-2026-08-21"`

  - `"compact-2026-09-04"`

  - `"inline-tools-2026-09-15"`

  - `"mcp-client-2026-09-15"`

  - `"ce-plugins-2026-09-01"`

  - `"spend-limit-reads-2026-09-26"`

  - `"telemetry-destinations-2026-08-11"`

  - `"webhooks-2026-10-07"`

  - `"admin-user-sign-out-2026-10-08"`

  - `"message-threads-2026-08-12"`

  - `"analytics-usage-cost-2026-08-24"`

  - `"experimental-claude-tag-2026-10-21"`

  - `"admin-ip-allowlist-2026-10-22"`

  - `"ce-claude-code-managed-settings-2026-10-06"`

  - `"ce-connectors-2026-09-16"`

  - `"ce-project-tags-2026-10-09"`

  - `"efs-2026-10-01"`

  - `"google-managed-data-controls-2026-09-01"`

  - `"mcp-client-2026-11-21"`

  - `"platform-efs-attestation-2026-11-05"`

  - `"resumption-2026-10-08"`

  - `"thinking-display-titles-2026-12-01"`

  - `"user-profiles-billing-2026-10-01"`

- `"anthropic-workspace-id": optional string`

  Optional header to select the Workspace for this request. The value is a Workspace ID (for example, `wrkspc_011CZkZaBF1tNoB5wlCeusgy`).

  Only needed for credentials that can act on more than one Workspace. A credential that belongs to a specific Workspace may omit it; if sent, it must match that Workspace.

### Body parameters

- `agent: string or BetaManagedAgentsAgentParams`

  Agent to deploy. Accepts the `agent` ID string, which pins the latest version, or an `agent` object with both id and version specified. The agent must exist and not be archived.

  - `string`

  - `BetaManagedAgentsAgentParams object`

    Specification for an Agent. Provide a specific `version` or use the short-form `agent="agent_id"` for the most recent version

    - `type: "agent"`

    - `id: string`

      The `agent` ID.

      minLength: 1, maxLength: 128

    - `version: optional number`

      The specific `agent` version to use. Omit to use the latest version. Must be at least 1 if specified.

      format: int32

- `environment_id: string`

  ID of the `environment` defining the container configuration for sessions created from this deployment.

  minLength: 1, maxLength: 128

- `initial_events: array of BetaManagedAgentsDeploymentInitialEventParams`

  Events to send to each session immediately after creation. At least 1, maximum 50.

  - `BetaManagedAgentsUserMessageEventParams object`

    Parameters for sending a user message to the session.

    - `type: "user.message"`

    - `content: array of BetaManagedAgentsTextBlock or BetaManagedAgentsImageBlock or BetaManagedAgentsDocumentBlock or BetaManagedAgentsRedactedBlock`

      Array of content blocks for the user message.

      - `BetaManagedAgentsTextBlock object`

        Regular text content.

        - `type: "text"`

        - `text: string`

          The text content.

          minLength: 1

      - `BetaManagedAgentsImageBlock object`

        Image content specified directly as base64 data or as a reference via a URL.

        - `type: "image"`

        - `source: BetaManagedAgentsBase64ImageSource or BetaManagedAgentsURLImageSource or BetaManagedAgentsFileImageSource`

          The source of the image data.

          - `BetaManagedAgentsBase64ImageSource object`

            Base64-encoded image data.

            - `type: "base64"`

            - `data: string`

              Base64-encoded image data.

              minLength: 1

            - `media_type: string`

              MIME type of the image (e.g., "image/png", "image/jpeg", "image/gif", "image/webp").

              minLength: 1

          - `BetaManagedAgentsURLImageSource object`

            Image referenced by URL.

            - `type: "url"`

            - `url: string`

              URL of the image to fetch.

              minLength: 1

          - `BetaManagedAgentsFileImageSource object`

            Image referenced by file ID.

            - `type: "file"`

            - `file_id: string`

              ID of a previously uploaded file.

              minLength: 1

      - `BetaManagedAgentsDocumentBlock object`

        Document content, either specified directly as base64 data, as text, or as a reference via a URL.

        - `type: "document"`

        - `source: BetaManagedAgentsBase64DocumentSource or BetaManagedAgentsPlainTextDocumentSource or BetaManagedAgentsURLDocumentSource or BetaManagedAgentsFileDocumentSource`

          The source of the document data.

          - `BetaManagedAgentsBase64DocumentSource object`

            Base64-encoded document data.

            - `type: "base64"`

            - `data: string`

              Base64-encoded document data.

              minLength: 1

            - `media_type: string`

              MIME type of the document (e.g., "application/pdf").

              minLength: 1

          - `BetaManagedAgentsPlainTextDocumentSource object`

            Plain text document content.

            - `type: "text"`

            - `data: string`

              The plain text content.

              minLength: 1

            - `media_type: "text/plain"`

              MIME type of the text content. Must be "text/plain".

          - `BetaManagedAgentsURLDocumentSource object`

            Document referenced by URL.

            - `type: "url"`

            - `url: string`

              URL of the document to fetch.

              minLength: 1

          - `BetaManagedAgentsFileDocumentSource object`

            Document referenced by file ID.

            - `type: "file"`

            - `file_id: string`

              ID of a previously uploaded file.

              minLength: 1

        - `context: optional string or null`

          Additional context about the document for the model.

        - `title: optional string or null`

          The title of the document.

      - `BetaManagedAgentsRedactedBlock object`

        Placeholder for content withheld by Anthropic model policy.

        - `type: "redacted"`

  - `BetaManagedAgentsUserDefineOutcomeEventParams object`

    Parameters for defining an outcome the agent should work toward. The agent begins work on receipt.

    - `type: "user.define_outcome"`

    - `description: string`

      What the agent should produce. This is the task specification.

    - `rubric: BetaManagedAgentsFileRubricParams or BetaManagedAgentsTextRubricParams`

      How to grade the outcome. Text or file reference.

      - `BetaManagedAgentsFileRubricParams object`

        Rubric referenced by a file uploaded via the Files API.

        - `type: "file"`

        - `file_id: string`

          ID of the rubric file.

      - `BetaManagedAgentsTextRubricParams object`

        Rubric content provided inline as text.

        - `type: "text"`

        - `content: string`

          Rubric content. Plain text or markdown — the grader treats it as freeform text. Maximum 262144 characters.

          maxLength: 262144

    - `max_iterations: optional number or null`

      Eval→revision cycles before giving up. Default 3, max 20.

      format: int32

  - `BetaManagedAgentsSystemMessageEventParams object`

    Privileged context for the accompanying turn and all subsequent turns, appended to the session's system context as a `role: "system"` turn rather than replacing the top-level system prompt. At most one per request: it must be the final event and immediately follow the `user.message`, `user.tool_result`, or `user.custom_tool_result` it accompanies. Only supported on models that accept mid-conversation system messages.

    - `type: "system.message"`

    - `content: array of BetaManagedAgentsSystemContentBlock`

      System content blocks to append. Text-only.

      - `type: "text"`

      - `text: string`

        The text content.

        minLength: 1

- `name: string`

  Human-readable name for the deployment.

  minLength: 1, maxLength: 256

- `async_tools: optional BetaManagedAgentsSessionAsyncToolsParams`

  Whether the agent can keep working and respond to messages while its tool calls run. Applies to each session created from this deployment. With `enabled`, the request gets a 400 if a model that the agent can use does not support async tools. Defaults to `{"type": "disabled"}`.

  - `BetaManagedAgentsSessionAsyncToolsEnabledParams object`

    The agent can keep working while its tool calls run.

    - `type: "enabled"`

  - `BetaManagedAgentsSessionAsyncToolsDisabledParams object`

    The agent waits for the results of its tool calls before resuming work.

    - `type: "disabled"`

- `budget: optional BetaManagedAgentsBudgetLimit or null`

  Enforced spend ceiling stamped onto each session created from this deployment, copied at session-creation time. Omit to leave sessions uncapped. The deployment agent's model must have a public list price, or the request is rejected; a multiagent roster is re-validated in full when each fire copies the cap, which fails closed the same way.

  - `type: "limit"`

  - `max_list_cost: BetaMonetaryAmount`

    Maximum list cost the session may accrue. List price is used regardless of any negotiated discount, so the cap fires at or before the actual charge.

    - `amount: string`

      Amount in minor units of the currency, as an integer decimal string with no leading zeros: "2500" is $25.00 and "50" is fifty cents. A string rather than a number so no float rounding is ever applied.

      maxLength: 19, pattern: ^(0|[1-9]\d*)$

    - `currency: BetaCurrency`

      Uppercase ISO-4217 currency code. `USD` is the only currency currently supported; the accepted set is closed and grows only when a new currency is priced.

- `description: optional string or null`

  Description of what the deployment does.

  maxLength: 2048

- `metadata: optional map[string]`

  Arbitrary key-value metadata. Maximum 16 pairs, keys up to 64 chars, values up to 512 chars.

- `resources: optional array of BetaManagedAgentsGitHubRepositoryResourceParams or BetaManagedAgentsFileResourceParams or BetaManagedAgentsMemoryStoreResourceParam`

  Resources (e.g. repositories, files) to mount into each session's container. Maximum 500.

  - `BetaManagedAgentsGitHubRepositoryResourceParams object`

    Mount a GitHub repository into the session's container.

    - `type: "github_repository"`

    - `url: string`

      Github URL of the repository

      minLength: 1, maxLength: 2048

    - `authorization_token: optional string`

      GitHub authorization token used to clone the repository. Required for private repositories; optional for public ones.

      minLength: 1, maxLength: 4096

    - `checkout: optional BetaManagedAgentsBranchCheckout or BetaManagedAgentsCommitCheckout or null`

      Branch or commit to check out. Defaults to the repository's default branch.

      - `BetaManagedAgentsBranchCheckout object`

        - `type: "branch"`

        - `name: string`

          Branch name to check out.

          minLength: 1, maxLength: 255

      - `BetaManagedAgentsCommitCheckout object`

        - `type: "commit"`

        - `sha: string`

          Full commit SHA to check out.

          minLength: 7, maxLength: 64, pattern: ^[0-9a-fA-F]+$

    - `mount_path: optional string or null`

      Mount path in the container. Defaults to `/workspace/<repo-name>`.

      minLength: 1, maxLength: 4096

  - `BetaManagedAgentsFileResourceParams object`

    Mount a file uploaded via the Files API into the session.

    - `type: "file"`

    - `file_id: string`

      ID of a previously uploaded file.

      minLength: 1, maxLength: 128

    - `mount_path: optional string or null`

      Mount path in the container. Defaults to `/mnt/session/uploads/<file_id>`.

      minLength: 1, maxLength: 4096

  - `BetaManagedAgentsMemoryStoreResourceParam object`

    Parameters for attaching a memory store to an agent session.

    - `type: "memory_store"`

    - `memory_store_id: string`

      The memory store ID (memstore_...). Must belong to the caller's organization and workspace.

      pattern: ^memstore_[a-zA-Z0-9_]+$

    - `access: optional "read_write" or "read_only" or null`

      Access mode for the mounted store. Defaults to read_write. read_only mounts the store as a read-only filesystem.

      - `"read_write"`

      - `"read_only"`

    - `instructions: optional string or null`

      Per-attachment guidance for the agent on how to use this store. Rendered into the memory section of the system prompt. Max 4096 chars.

      maxLength: 4096

- `schedule: optional BetaManagedAgentsScheduleParams or null`

  Optional recurring cron schedule. When present, the deployment fires automatically. Both expression and timezone are required when schedule is set.

  - `type: "cron"`

  - `expression: string`

    5-field POSIX cron expression: minute hour day-of-month month day-of-week (e.g., "0 9 * * 1-5" for weekdays at 9am). Day-of-week is 0-7 where 0 and 7 both mean Sunday. Extended cron syntax - seconds or year fields, and the special characters L, W, #, and ? - is not supported, nor are predefined shortcuts (@daily).

    minLength: 1, maxLength: 256

  - `timezone: string`

    Required. IANA timezone identifier (e.g., "America/Los_Angeles", "UTC"). Validated against the IANA timezone database.

    minLength: 1

- `vault_ids: optional array of string`

  Vault IDs for stored credentials the agent can use during sessions created from this deployment. Maximum 50.

### Returns

- `BetaManagedAgentsDeployment object`

  A deployment is a configured instance of an agent — it binds the agent to everything needed to run it autonomously: an environment, credentials, initial events, and an optional schedule.

  - `type: "deployment"`

  - `id: string`

    Unique identifier for this deployment.

  - `agent: BetaManagedAgentsAgentReference`

    Reference to the agent this deployment runs, resolved to a concrete version.

    - `type: "agent"`

    - `id: string`

    - `version: number`

      format: int32

  - `archived_at: string or null`

    Time the deployment was archived. Null if not archived.

    format: date-time

  - `async_tools: BetaManagedAgentsSessionAsyncTools`

    Whether the agent can keep working and respond to messages while its tool calls run. Applies to each session created from this deployment.

    - `BetaManagedAgentsSessionAsyncToolsEnabled object`

      The agent can keep working while its tool calls run.

      - `type: "enabled"`

    - `BetaManagedAgentsSessionAsyncToolsDisabled object`

      The agent waits for the results of its tool calls before resuming work.

      - `type: "disabled"`

  - `created_at: string`

    Time the deployment was created.

    format: date-time

  - `description: string or null`

    Description of what the deployment does.

  - `environment_id: string`

    ID of the `environment` where sessions run.

  - `initial_events: array of BetaManagedAgentsDeploymentInitialEvent`

    Events sent to each session immediately after creation.

    - `BetaManagedAgentsDeploymentUserMessageEvent object`

      A user message sent to the session.

      - `type: "user.message"`

      - `content: array of BetaManagedAgentsTextBlock or BetaManagedAgentsImageBlock or BetaManagedAgentsDocumentBlock or BetaManagedAgentsRedactedBlock`

        Array of content blocks for the user message.

        - `BetaManagedAgentsTextBlock object`

          Regular text content.

          - `type: "text"`

          - `text: string`

            The text content.

            minLength: 1

        - `BetaManagedAgentsImageBlock object`

          Image content specified directly as base64 data or as a reference via a URL.

          - `type: "image"`

          - `source: BetaManagedAgentsBase64ImageSource or BetaManagedAgentsURLImageSource or BetaManagedAgentsFileImageSource`

            The source of the image data.

            - `BetaManagedAgentsBase64ImageSource object`

              Base64-encoded image data.

              - `type: "base64"`

              - `data: string`

                Base64-encoded image data.

                minLength: 1

              - `media_type: string`

                MIME type of the image (e.g., "image/png", "image/jpeg", "image/gif", "image/webp").

                minLength: 1

            - `BetaManagedAgentsURLImageSource object`

              Image referenced by URL.

              - `type: "url"`

              - `url: string`

                URL of the image to fetch.

                minLength: 1

            - `BetaManagedAgentsFileImageSource object`

              Image referenced by file ID.

              - `type: "file"`

              - `file_id: string`

                ID of a previously uploaded file.

                minLength: 1

        - `BetaManagedAgentsDocumentBlock object`

          Document content, either specified directly as base64 data, as text, or as a reference via a URL.

          - `type: "document"`

          - `source: BetaManagedAgentsBase64DocumentSource or BetaManagedAgentsPlainTextDocumentSource or BetaManagedAgentsURLDocumentSource or BetaManagedAgentsFileDocumentSource`

            The source of the document data.

            - `BetaManagedAgentsBase64DocumentSource object`

              Base64-encoded document data.

              - `type: "base64"`

              - `data: string`

                Base64-encoded document data.

                minLength: 1

              - `media_type: string`

                MIME type of the document (e.g., "application/pdf").

                minLength: 1

            - `BetaManagedAgentsPlainTextDocumentSource object`

              Plain text document content.

              - `type: "text"`

              - `data: string`

                The plain text content.

                minLength: 1

              - `media_type: "text/plain"`

                MIME type of the text content. Must be "text/plain".

            - `BetaManagedAgentsURLDocumentSource object`

              Document referenced by URL.

              - `type: "url"`

              - `url: string`

                URL of the document to fetch.

                minLength: 1

            - `BetaManagedAgentsFileDocumentSource object`

              Document referenced by file ID.

              - `type: "file"`

              - `file_id: string`

                ID of a previously uploaded file.

                minLength: 1

          - `context: optional string or null`

            Additional context about the document for the model.

          - `title: optional string or null`

            The title of the document.

        - `BetaManagedAgentsRedactedBlock object`

          Placeholder for content withheld by Anthropic model policy.

          - `type: "redacted"`

    - `BetaManagedAgentsDeploymentUserDefineOutcomeEvent object`

      An outcome the agent should work toward. The agent begins work on receipt.

      - `type: "user.define_outcome"`

      - `description: string`

        What the agent should produce. This is the task specification.

      - `rubric: BetaManagedAgentsFileRubric or BetaManagedAgentsTextRubric`

        How to grade the outcome. Text or file reference.

        - `BetaManagedAgentsFileRubric object`

          Rubric referenced by a file uploaded via the Files API.

          - `type: "file"`

          - `file_id: string`

            ID of the rubric file.

        - `BetaManagedAgentsTextRubric object`

          Rubric content provided inline as text.

          - `type: "text"`

          - `content: string`

            Rubric content. Plain text or markdown — the grader treats it as freeform text.

      - `max_iterations: optional number or null`

        Eval→revision cycles before giving up. Default 3, max 20.

        format: int32

    - `BetaManagedAgentsDeploymentSystemMessageEvent object`

      Privileged context for the accompanying turn and all subsequent turns, appended to the session's system context as a `role: "system"` turn rather than replacing the top-level system prompt.

      - `type: "system.message"`

      - `content: array of BetaManagedAgentsSystemContentBlock`

        System content blocks to append. Text-only.

        - `type: "text"`

        - `text: string`

          The text content.

          minLength: 1

  - `metadata: map[string]`

    Arbitrary key-value metadata. Maximum 16 pairs.

  - `name: string`

    Human-readable name.

  - `paused_reason: BetaManagedAgentsDeploymentPausedReason or null`

    Why the deployment is `paused`. Non-null exactly when `status` is `paused`; null otherwise.

    - `BetaManagedAgentsManualDeploymentPausedReason object`

      The caller invoked the pause endpoint on the deployment.

      - `type: "manual"`

    - `BetaManagedAgentsErrorDeploymentPausedReason object`

      A scheduled fire recorded a failed run whose error auto-pauses the deployment.

      - `type: "error"`

      - `error: BetaManagedAgentsDeploymentPausedReasonErrorObject`

        The failed run's error.

        - `BetaManagedAgentsEnvironmentArchivedDeploymentPausedReasonErrorObject object`

          The deployment's environment was archived.

          - `type: "environment_archived_error"`

        - `BetaManagedAgentsAgentArchivedDeploymentPausedReasonErrorObject object`

          The deployment's agent was archived.

          - `type: "agent_archived_error"`

        - `BetaManagedAgentsEnvironmentNotFoundDeploymentPausedReasonErrorObject object`

          The deployment's environment no longer exists.

          - `type: "environment_not_found_error"`

        - `BetaManagedAgentsVaultNotFoundDeploymentPausedReasonErrorObject object`

          A vault referenced by the deployment no longer exists.

          - `type: "vault_not_found_error"`

        - `BetaManagedAgentsFileNotFoundDeploymentPausedReasonErrorObject object`

          A file resource referenced by the deployment no longer exists.

          - `type: "file_not_found_error"`

        - `BetaManagedAgentsSessionResourceNotFoundDeploymentPausedReasonErrorObject object`

          A referenced resource no longer exists and its kind was not reported.

          - `type: "session_resource_not_found_error"`

        - `BetaManagedAgentsWorkspaceArchivedDeploymentPausedReasonErrorObject object`

          The deployment's workspace was archived.

          - `type: "workspace_archived_error"`

        - `BetaManagedAgentsOrganizationDisabledDeploymentPausedReasonErrorObject object`

          The deployment's organization is disabled.

          - `type: "organization_disabled_error"`

        - `BetaManagedAgentsMemoryStoreArchivedDeploymentPausedReasonErrorObject object`

          A memory store referenced by the deployment is archived.

          - `type: "memory_store_archived_error"`

        - `BetaManagedAgentsSkillNotFoundDeploymentPausedReasonErrorObject object`

          A skill referenced by the deployment's agent no longer exists.

          - `type: "skill_not_found_error"`

        - `BetaManagedAgentsVaultArchivedDeploymentPausedReasonErrorObject object`

          A vault referenced by the deployment is archived.

          - `type: "vault_archived_error"`

        - `BetaManagedAgentsUnknownDeploymentPausedReasonErrorObject object`

          An unrecognized error auto-paused the deployment. A fallback variant; matches a run whose `error.type` is `unknown_error`.

          - `type: "unknown_error"`

        - `BetaManagedAgentsSelfHostedResourcesUnsupportedDeploymentPausedReasonErrorObject object`

          The deployment configures resources, but its environment is self-hosted and cannot mount them.

          - `type: "self_hosted_resources_unsupported_error"`

        - `BetaManagedAgentsMCPEgressBlockedDeploymentPausedReasonErrorObject object`

          An MCP server host used by the deployment's agent is blocked by the environment's network policy.

          - `type: "mcp_egress_blocked_error"`

  - `resources: array of BetaManagedAgentsSessionResourceConfig`

    Resources attached to sessions created from this deployment. Echoes the input minus write-only credentials.

    - `BetaManagedAgentsGitHubRepositoryResourceConfig object`

      A GitHub repository mounted into each session's container. The authorization token is write-only and never returned.

      - `type: "github_repository"`

      - `url: string`

        Github URL of the repository

      - `checkout: optional BetaManagedAgentsBranchCheckout or BetaManagedAgentsCommitCheckout or null`

        Branch or commit to check out. Defaults to the repository's default branch.

        - `BetaManagedAgentsBranchCheckout object`

          - `type: "branch"`

          - `name: string`

            Branch name to check out.

            minLength: 1, maxLength: 255

        - `BetaManagedAgentsCommitCheckout object`

          - `type: "commit"`

          - `sha: string`

            Full commit SHA to check out.

            minLength: 7, maxLength: 64, pattern: ^[0-9a-fA-F]+$

      - `mount_path: optional string or null`

        Mount path in the container. Defaults to `/workspace/<repo-name>`.

    - `BetaManagedAgentsFileResourceConfig object`

      A file mounted into each session's container.

      - `type: "file"`

      - `file_id: string`

        ID of a previously uploaded file.

      - `mount_path: optional string or null`

        Mount path in the container. Defaults to `/mnt/session/uploads/<file_id>`.

    - `BetaManagedAgentsMemoryStoreResourceConfig object`

      A memory store attached to each session created from this deployment.

      - `type: "memory_store"`

      - `memory_store_id: string`

        The memory store ID (memstore_...). Must belong to the caller's organization and workspace.

      - `access: optional "read_write" or "read_only" or null`

        Access mode for the mounted store. Defaults to `read_write`. `read_only` mounts the store as a read-only filesystem.

        - `"read_write"`

        - `"read_only"`

      - `instructions: optional string or null`

        Per-attachment guidance for the agent on how to use this store. Rendered into the memory section of the system prompt. Max 4096 chars.

  - `schedule: BetaManagedAgentsSchedule or null`

    Recurring cron schedule. Presence enables scheduled execution; null means manual-only. Includes computed timestamps (next fire times, last run) on the cron variant.

    - `type: "cron"`

    - `expression: string`

      5-field POSIX cron expression: minute hour day-of-month month day-of-week (e.g., "0 9 * * 1-5" for weekdays at 9am). Day-of-week is 0-7 where 0 and 7 both mean Sunday. Extended cron syntax - seconds or year fields, and the special characters L, W, #, and ? - is not supported, nor are predefined shortcuts (@daily).

      minLength: 1, maxLength: 256

    - `timezone: string`

      IANA timezone identifier (e.g., "America/Los_Angeles", "UTC").

      minLength: 1

    - `last_run_at: optional string or null`

      Time the most recent scheduled run actually started. Null until one completes; preserved after the deployment is archived. Manual runs do not update this.

      format: date-time

    - `upcoming_runs_at: optional array of string`

      Up to 5 timestamps of upcoming cron occurrences. Non-empty for active and paused deployments (reflects what the schedule would do if unpaused); empty once the deployment is archived (`archived_at` set). Each fire is offset by a small per-schedule jitter, so a run will actually start at or shortly after its listed time.

  - `status: BetaManagedAgentsDeploymentStatus`

    Computed status of the deployment: `active` or `paused`. Archived deployments report `active` with `archived_at` set.

    - `"active"`

      The deployment is active and can run sessions. Archived deployments also report this status; check `archived_at` to distinguish them.

    - `"paused"`

      The deployment is paused. Autonomous triggers are suppressed; manual runs are still permitted.

  - `updated_at: string`

    Time the deployment was last updated.

    format: date-time

  - `vault_ids: array of string`

    Vault IDs supplying stored credentials for sessions created from this deployment.

  - `budget: optional BetaManagedAgentsBudgetLimit or null`

    Spend ceiling stamped onto each session created from this deployment. Absent when no budget is set.

    - `type: "limit"`

    - `max_list_cost: BetaMonetaryAmount`

      Maximum list cost the session may accrue. List price is used regardless of any negotiated discount, so the cap fires at or before the actual charge.

      - `amount: string`

        Amount in minor units of the currency, as an integer decimal string with no leading zeros: "2500" is $25.00 and "50" is fifty cents. A string rather than a number so no float rounding is ever applied.

        maxLength: 19, pattern: ^(0|[1-9]\d*)$

      - `currency: BetaCurrency`

        Uppercase ISO-4217 currency code. `USD` is the only currency currently supported; the accepted set is closed and grows only when a new currency is priced.

### Example

```bash
curl https://api.anthropic.com/v1/deployments \
    -H 'Content-Type: application/json' \
    -H 'anthropic-version: 2026-10-21' \
    -H 'anthropic-beta: managed-agents-2026-04-01' \
    -H "Authorization: Bearer $ANTHROPIC_API_KEY" \
    -d '{
          "agent": {
            "id": "agent_011CZkYpogX7uDKUyvBTophP",
            "type": "agent"
          },
          "environment_id": "env_011CZkZ9X2dpNyB7HsEFoRfW",
          "initial_events": [
            {
              "content": [
                {
                  "text": "Compile yesterday'\''s orders into report.md.",
                  "type": "text"
                }
              ],
              "type": "user.message"
            }
          ],
          "name": "Daily order report",
          "schedule": {
            "expression": "0 9 * * 1-5",
            "timezone": "America/Los_Angeles",
            "type": "cron"
          }
        }'
```

#### Response (200)

```json
{
  "id": "depl_011CZkZcDH3vPqd7xnEfwTai",
  "agent": {
    "id": "agent_011CZkYpogX7uDKUyvBTophP",
    "type": "agent",
    "version": 1
  },
  "archived_at": null,
  "async_tools": {
    "type": "disabled"
  },
  "created_at": "2026-03-15T10:00:00Z",
  "description": "Compiles yesterday's orders into a report every weekday morning.",
  "environment_id": "env_011CZkZ9X2dpNyB7HsEFoRfW",
  "initial_events": [
    {
      "content": [
        {
          "text": "Compile yesterday's orders into report.md.",
          "type": "text"
        }
      ],
      "type": "user.message"
    }
  ],
  "metadata": {},
  "name": "Daily order report",
  "paused_reason": null,
  "resources": [],
  "schedule": {
    "expression": "0 9 * * 1-5",
    "timezone": "America/Los_Angeles",
    "type": "cron",
    "last_run_at": "2026-03-16T16:00:09Z",
    "upcoming_runs_at": [
      "2026-03-17T16:00:00Z",
      "2026-03-18T16:00:00Z"
    ]
  },
  "status": "active",
  "type": "deployment",
  "updated_at": "2026-03-15T10:00:00Z",
  "vault_ids": [
    "vlt_011CZkZDLs7fYzm1hXNPeRjv"
  ],
  "budget": {
    "max_list_cost": {
      "amount": "2500",
      "currency": "USD"
    },
    "type": "limit"
  }
}
```

### Example (Claude Platform on AWS)

```bash
curl https://aws-external-anthropic.$AWS_REGION.api.aws/v1/deployments \
    -H 'Content-Type: application/json' \
    -H 'anthropic-version: 2026-10-21' \
    -H 'anthropic-beta: managed-agents-2026-04-01' \
    --aws-sigv4 "aws:amz:$AWS_REGION:aws-external-anthropic" \
    --user "$AWS_ACCESS_KEY_ID:$AWS_SECRET_ACCESS_KEY" \
    -H "x-amz-security-token: $AWS_SESSION_TOKEN" \
    -H "anthropic-workspace-id: $ANTHROPIC_AWS_WORKSPACE_ID" \
    -d '{
          "agent": {
            "id": "agent_011CZkYpogX7uDKUyvBTophP",
            "type": "agent"
          },
          "environment_id": "env_011CZkZ9X2dpNyB7HsEFoRfW",
          "initial_events": [
            {
              "content": [
                {
                  "text": "Compile yesterday'\''s orders into report.md.",
                  "type": "text"
                }
              ],
              "type": "user.message"
            }
          ],
          "name": "Daily order report",
          "schedule": {
            "expression": "0 9 * * 1-5",
            "timezone": "America/Los_Angeles",
            "type": "cron"
          }
        }'
```

### Example (Google Cloud, Anthropic managed)

```bash
curl https://claude.googleapis.com/v1/projects/$ANTHROPIC_GOOGLE_CLOUD_PROJECT/locations/global/workspaces/$ANTHROPIC_GOOGLE_CLOUD_WORKSPACE_ID/invoke/v1/deployments \
    -H 'Content-Type: application/json' \
    -H 'anthropic-version: 2026-10-21' \
    -H 'anthropic-beta: managed-agents-2026-04-01' \
    -H "Authorization: Bearer $(gcloud auth application-default print-access-token)" \
    -d '{
          "agent": {
            "id": "agent_011CZkYpogX7uDKUyvBTophP",
            "type": "agent"
          },
          "environment_id": "env_011CZkZ9X2dpNyB7HsEFoRfW",
          "initial_events": [
            {
              "content": [
                {
                  "text": "Compile yesterday'\''s orders into report.md.",
                  "type": "text"
                }
              ],
              "type": "user.message"
            }
          ],
          "name": "Daily order report",
          "schedule": {
            "expression": "0 9 * * 1-5",
            "timezone": "America/Los_Angeles",
            "type": "cron"
          }
        }'
```

## List Deployments

**GET** `/v1/deployments`

List Deployments

### Query parameters

- `agent_id: optional string`

  Filter by agent ID.

- `"created_at[gte]": optional string`

  Return deployments created at or after this time (inclusive).

  format: date-time

- `"created_at[lte]": optional string`

  Return deployments created at or before this time (inclusive).

  format: date-time

- `include_archived: optional boolean`

  When true, includes archived deployments. Default: false (exclude archived).

- `limit: optional number`

  Maximum results per page. Default 20, maximum 100.

  format: int32, maximum: 100

- `page: optional string`

  Opaque pagination cursor.

- `status: optional BetaManagedAgentsDeploymentStatus`

  Filter by status: `active` or `paused`. Omit for both. To include archived deployments, use `include_archived` instead; the two cannot be combined.

  - `"active"`

    The deployment is active and can run sessions. Archived deployments also report this status; check `archived_at` to distinguish them.

  - `"paused"`

    The deployment is paused. Autonomous triggers are suppressed; manual runs are still permitted.

### Headers

- `"anthropic-version": optional string`

  The version of the Claude API you want to use.

  Read more about versioning and our version history [here](https://platform.claude.com/docs/en/api/versioning?sdk=http).

- `"anthropic-beta": optional array of AnthropicBeta`

  This endpoint is in beta: requests must send `managed-agents-2026-04-01` in this header.

  - `string`

  - `"computer-use-2024-10-22"`

  - `"computer-use-2025-01-24"`

  - `"output-128k-2025-02-19"`

  - `"mcp-client-2025-04-04"`

  - `"mcp-client-2025-11-20"`

  - `"dev-full-thinking-2025-05-14"`

  - `"interleaved-thinking-2025-05-14"`

  - `"code-execution-2025-05-22"`

  - `"context-1m-2025-08-07"`

  - `"context-management-2025-06-27"`

  - `"model-context-window-exceeded-2025-08-26"`

  - `"fast-mode-2026-02-01"`

  - `"output-300k-2026-03-24"`

  - `"user-profiles-2026-03-24"`

  - `"user-profiles-2026-08-18"`

  - `"user-profiles-2026-09-04"`

  - `"advisor-tool-2026-03-01"`

  - `"managed-agents-2026-04-01"`

  - `"dreaming-2026-04-21"`

  - `"thinking-token-count-2026-05-13"`

  - `"server-side-fallback-2026-06-01"`

  - `"server-side-fallback-2026-07-01"`

  - `"fallback-credit-2026-06-01"`

  - `"fallback-credit-2026-07-01"`

  - `"agent-memory-2026-07-22"`

  - `"mid-conversation-tool-changes-2026-07-01"`

  - `"compact-2026-01-12"`

  - `"computer-use-2025-11-24"`

  - `"mcp-tunnels-2026-06-22"`

  - `"structured-outputs-2025-11-13"`

  - `"task-budgets-2026-03-13"`

  - `"thinking-display-updates-2026-08-18"`

  - `"mid-conversation-output-config-2026-07-01"`

  - `"thinking-binding-controls-2026-08-01"`

  - `"mid-conversation-system-clear-at-2026-08-21"`

  - `"compact-2026-09-04"`

  - `"inline-tools-2026-09-15"`

  - `"mcp-client-2026-09-15"`

  - `"ce-plugins-2026-09-01"`

  - `"spend-limit-reads-2026-09-26"`

  - `"telemetry-destinations-2026-08-11"`

  - `"webhooks-2026-10-07"`

  - `"admin-user-sign-out-2026-10-08"`

  - `"message-threads-2026-08-12"`

  - `"analytics-usage-cost-2026-08-24"`

  - `"experimental-claude-tag-2026-10-21"`

  - `"admin-ip-allowlist-2026-10-22"`

  - `"ce-claude-code-managed-settings-2026-10-06"`

  - `"ce-connectors-2026-09-16"`

  - `"ce-project-tags-2026-10-09"`

  - `"efs-2026-10-01"`

  - `"google-managed-data-controls-2026-09-01"`

  - `"mcp-client-2026-11-21"`

  - `"platform-efs-attestation-2026-11-05"`

  - `"resumption-2026-10-08"`

  - `"thinking-display-titles-2026-12-01"`

  - `"user-profiles-billing-2026-10-01"`

- `"anthropic-workspace-id": optional string`

  Optional header to select the Workspace for this request. The value is a Workspace ID (for example, `wrkspc_011CZkZaBF1tNoB5wlCeusgy`).

  Only needed for credentials that can act on more than one Workspace. A credential that belongs to a specific Workspace may omit it; if sent, it must match that Workspace.

### Returns

- `data: array of BetaManagedAgentsDeployment`

  List of deployments.

  - `type: "deployment"`

  - `id: string`

    Unique identifier for this deployment.

  - `agent: BetaManagedAgentsAgentReference`

    Reference to the agent this deployment runs, resolved to a concrete version.

    - `type: "agent"`

    - `id: string`

    - `version: number`

      format: int32

  - `archived_at: string or null`

    Time the deployment was archived. Null if not archived.

    format: date-time

  - `async_tools: BetaManagedAgentsSessionAsyncTools`

    Whether the agent can keep working and respond to messages while its tool calls run. Applies to each session created from this deployment.

    - `BetaManagedAgentsSessionAsyncToolsEnabled object`

      The agent can keep working while its tool calls run.

      - `type: "enabled"`

    - `BetaManagedAgentsSessionAsyncToolsDisabled object`

      The agent waits for the results of its tool calls before resuming work.

      - `type: "disabled"`

  - `created_at: string`

    Time the deployment was created.

    format: date-time

  - `description: string or null`

    Description of what the deployment does.

  - `environment_id: string`

    ID of the `environment` where sessions run.

  - `initial_events: array of BetaManagedAgentsDeploymentInitialEvent`

    Events sent to each session immediately after creation.

    - `BetaManagedAgentsDeploymentUserMessageEvent object`

      A user message sent to the session.

      - `type: "user.message"`

      - `content: array of BetaManagedAgentsTextBlock or BetaManagedAgentsImageBlock or BetaManagedAgentsDocumentBlock or BetaManagedAgentsRedactedBlock`

        Array of content blocks for the user message.

        - `BetaManagedAgentsTextBlock object`

          Regular text content.

          - `type: "text"`

          - `text: string`

            The text content.

            minLength: 1

        - `BetaManagedAgentsImageBlock object`

          Image content specified directly as base64 data or as a reference via a URL.

          - `type: "image"`

          - `source: BetaManagedAgentsBase64ImageSource or BetaManagedAgentsURLImageSource or BetaManagedAgentsFileImageSource`

            The source of the image data.

            - `BetaManagedAgentsBase64ImageSource object`

              Base64-encoded image data.

              - `type: "base64"`

              - `data: string`

                Base64-encoded image data.

                minLength: 1

              - `media_type: string`

                MIME type of the image (e.g., "image/png", "image/jpeg", "image/gif", "image/webp").

                minLength: 1

            - `BetaManagedAgentsURLImageSource object`

              Image referenced by URL.

              - `type: "url"`

              - `url: string`

                URL of the image to fetch.

                minLength: 1

            - `BetaManagedAgentsFileImageSource object`

              Image referenced by file ID.

              - `type: "file"`

              - `file_id: string`

                ID of a previously uploaded file.

                minLength: 1

        - `BetaManagedAgentsDocumentBlock object`

          Document content, either specified directly as base64 data, as text, or as a reference via a URL.

          - `type: "document"`

          - `source: BetaManagedAgentsBase64DocumentSource or BetaManagedAgentsPlainTextDocumentSource or BetaManagedAgentsURLDocumentSource or BetaManagedAgentsFileDocumentSource`

            The source of the document data.

            - `BetaManagedAgentsBase64DocumentSource object`

              Base64-encoded document data.

              - `type: "base64"`

              - `data: string`

                Base64-encoded document data.

                minLength: 1

              - `media_type: string`

                MIME type of the document (e.g., "application/pdf").

                minLength: 1

            - `BetaManagedAgentsPlainTextDocumentSource object`

              Plain text document content.

              - `type: "text"`

              - `data: string`

                The plain text content.

                minLength: 1

              - `media_type: "text/plain"`

                MIME type of the text content. Must be "text/plain".

            - `BetaManagedAgentsURLDocumentSource object`

              Document referenced by URL.

              - `type: "url"`

              - `url: string`

                URL of the document to fetch.

                minLength: 1

            - `BetaManagedAgentsFileDocumentSource object`

              Document referenced by file ID.

              - `type: "file"`

              - `file_id: string`

                ID of a previously uploaded file.

                minLength: 1

          - `context: optional string or null`

            Additional context about the document for the model.

          - `title: optional string or null`

            The title of the document.

        - `BetaManagedAgentsRedactedBlock object`

          Placeholder for content withheld by Anthropic model policy.

          - `type: "redacted"`

    - `BetaManagedAgentsDeploymentUserDefineOutcomeEvent object`

      An outcome the agent should work toward. The agent begins work on receipt.

      - `type: "user.define_outcome"`

      - `description: string`

        What the agent should produce. This is the task specification.

      - `rubric: BetaManagedAgentsFileRubric or BetaManagedAgentsTextRubric`

        How to grade the outcome. Text or file reference.

        - `BetaManagedAgentsFileRubric object`

          Rubric referenced by a file uploaded via the Files API.

          - `type: "file"`

          - `file_id: string`

            ID of the rubric file.

        - `BetaManagedAgentsTextRubric object`

          Rubric content provided inline as text.

          - `type: "text"`

          - `content: string`

            Rubric content. Plain text or markdown — the grader treats it as freeform text.

      - `max_iterations: optional number or null`

        Eval→revision cycles before giving up. Default 3, max 20.

        format: int32

    - `BetaManagedAgentsDeploymentSystemMessageEvent object`

      Privileged context for the accompanying turn and all subsequent turns, appended to the session's system context as a `role: "system"` turn rather than replacing the top-level system prompt.

      - `type: "system.message"`

      - `content: array of BetaManagedAgentsSystemContentBlock`

        System content blocks to append. Text-only.

        - `type: "text"`

        - `text: string`

          The text content.

          minLength: 1

  - `metadata: map[string]`

    Arbitrary key-value metadata. Maximum 16 pairs.

  - `name: string`

    Human-readable name.

  - `paused_reason: BetaManagedAgentsDeploymentPausedReason or null`

    Why the deployment is `paused`. Non-null exactly when `status` is `paused`; null otherwise.

    - `BetaManagedAgentsManualDeploymentPausedReason object`

      The caller invoked the pause endpoint on the deployment.

      - `type: "manual"`

    - `BetaManagedAgentsErrorDeploymentPausedReason object`

      A scheduled fire recorded a failed run whose error auto-pauses the deployment.

      - `type: "error"`

      - `error: BetaManagedAgentsDeploymentPausedReasonErrorObject`

        The failed run's error.

        - `BetaManagedAgentsEnvironmentArchivedDeploymentPausedReasonErrorObject object`

          The deployment's environment was archived.

          - `type: "environment_archived_error"`

        - `BetaManagedAgentsAgentArchivedDeploymentPausedReasonErrorObject object`

          The deployment's agent was archived.

          - `type: "agent_archived_error"`

        - `BetaManagedAgentsEnvironmentNotFoundDeploymentPausedReasonErrorObject object`

          The deployment's environment no longer exists.

          - `type: "environment_not_found_error"`

        - `BetaManagedAgentsVaultNotFoundDeploymentPausedReasonErrorObject object`

          A vault referenced by the deployment no longer exists.

          - `type: "vault_not_found_error"`

        - `BetaManagedAgentsFileNotFoundDeploymentPausedReasonErrorObject object`

          A file resource referenced by the deployment no longer exists.

          - `type: "file_not_found_error"`

        - `BetaManagedAgentsSessionResourceNotFoundDeploymentPausedReasonErrorObject object`

          A referenced resource no longer exists and its kind was not reported.

          - `type: "session_resource_not_found_error"`

        - `BetaManagedAgentsWorkspaceArchivedDeploymentPausedReasonErrorObject object`

          The deployment's workspace was archived.

          - `type: "workspace_archived_error"`

        - `BetaManagedAgentsOrganizationDisabledDeploymentPausedReasonErrorObject object`

          The deployment's organization is disabled.

          - `type: "organization_disabled_error"`

        - `BetaManagedAgentsMemoryStoreArchivedDeploymentPausedReasonErrorObject object`

          A memory store referenced by the deployment is archived.

          - `type: "memory_store_archived_error"`

        - `BetaManagedAgentsSkillNotFoundDeploymentPausedReasonErrorObject object`

          A skill referenced by the deployment's agent no longer exists.

          - `type: "skill_not_found_error"`

        - `BetaManagedAgentsVaultArchivedDeploymentPausedReasonErrorObject object`

          A vault referenced by the deployment is archived.

          - `type: "vault_archived_error"`

        - `BetaManagedAgentsUnknownDeploymentPausedReasonErrorObject object`

          An unrecognized error auto-paused the deployment. A fallback variant; matches a run whose `error.type` is `unknown_error`.

          - `type: "unknown_error"`

        - `BetaManagedAgentsSelfHostedResourcesUnsupportedDeploymentPausedReasonErrorObject object`

          The deployment configures resources, but its environment is self-hosted and cannot mount them.

          - `type: "self_hosted_resources_unsupported_error"`

        - `BetaManagedAgentsMCPEgressBlockedDeploymentPausedReasonErrorObject object`

          An MCP server host used by the deployment's agent is blocked by the environment's network policy.

          - `type: "mcp_egress_blocked_error"`

  - `resources: array of BetaManagedAgentsSessionResourceConfig`

    Resources attached to sessions created from this deployment. Echoes the input minus write-only credentials.

    - `BetaManagedAgentsGitHubRepositoryResourceConfig object`

      A GitHub repository mounted into each session's container. The authorization token is write-only and never returned.

      - `type: "github_repository"`

      - `url: string`

        Github URL of the repository

      - `checkout: optional BetaManagedAgentsBranchCheckout or BetaManagedAgentsCommitCheckout or null`

        Branch or commit to check out. Defaults to the repository's default branch.

        - `BetaManagedAgentsBranchCheckout object`

          - `type: "branch"`

          - `name: string`

            Branch name to check out.

            minLength: 1, maxLength: 255

        - `BetaManagedAgentsCommitCheckout object`

          - `type: "commit"`

          - `sha: string`

            Full commit SHA to check out.

            minLength: 7, maxLength: 64, pattern: ^[0-9a-fA-F]+$

      - `mount_path: optional string or null`

        Mount path in the container. Defaults to `/workspace/<repo-name>`.

    - `BetaManagedAgentsFileResourceConfig object`

      A file mounted into each session's container.

      - `type: "file"`

      - `file_id: string`

        ID of a previously uploaded file.

      - `mount_path: optional string or null`

        Mount path in the container. Defaults to `/mnt/session/uploads/<file_id>`.

    - `BetaManagedAgentsMemoryStoreResourceConfig object`

      A memory store attached to each session created from this deployment.

      - `type: "memory_store"`

      - `memory_store_id: string`

        The memory store ID (memstore_...). Must belong to the caller's organization and workspace.

      - `access: optional "read_write" or "read_only" or null`

        Access mode for the mounted store. Defaults to `read_write`. `read_only` mounts the store as a read-only filesystem.

        - `"read_write"`

        - `"read_only"`

      - `instructions: optional string or null`

        Per-attachment guidance for the agent on how to use this store. Rendered into the memory section of the system prompt. Max 4096 chars.

  - `schedule: BetaManagedAgentsSchedule or null`

    Recurring cron schedule. Presence enables scheduled execution; null means manual-only. Includes computed timestamps (next fire times, last run) on the cron variant.

    - `type: "cron"`

    - `expression: string`

      5-field POSIX cron expression: minute hour day-of-month month day-of-week (e.g., "0 9 * * 1-5" for weekdays at 9am). Day-of-week is 0-7 where 0 and 7 both mean Sunday. Extended cron syntax - seconds or year fields, and the special characters L, W, #, and ? - is not supported, nor are predefined shortcuts (@daily).

      minLength: 1, maxLength: 256

    - `timezone: string`

      IANA timezone identifier (e.g., "America/Los_Angeles", "UTC").

      minLength: 1

    - `last_run_at: optional string or null`

      Time the most recent scheduled run actually started. Null until one completes; preserved after the deployment is archived. Manual runs do not update this.

      format: date-time

    - `upcoming_runs_at: optional array of string`

      Up to 5 timestamps of upcoming cron occurrences. Non-empty for active and paused deployments (reflects what the schedule would do if unpaused); empty once the deployment is archived (`archived_at` set). Each fire is offset by a small per-schedule jitter, so a run will actually start at or shortly after its listed time.

  - `status: BetaManagedAgentsDeploymentStatus`

    Computed status of the deployment: `active` or `paused`. Archived deployments report `active` with `archived_at` set.

    - `"active"`

      The deployment is active and can run sessions. Archived deployments also report this status; check `archived_at` to distinguish them.

    - `"paused"`

      The deployment is paused. Autonomous triggers are suppressed; manual runs are still permitted.

  - `updated_at: string`

    Time the deployment was last updated.

    format: date-time

  - `vault_ids: array of string`

    Vault IDs supplying stored credentials for sessions created from this deployment.

  - `budget: optional BetaManagedAgentsBudgetLimit or null`

    Spend ceiling stamped onto each session created from this deployment. Absent when no budget is set.

    - `type: "limit"`

    - `max_list_cost: BetaMonetaryAmount`

      Maximum list cost the session may accrue. List price is used regardless of any negotiated discount, so the cap fires at or before the actual charge.

      - `amount: string`

        Amount in minor units of the currency, as an integer decimal string with no leading zeros: "2500" is $25.00 and "50" is fifty cents. A string rather than a number so no float rounding is ever applied.

        maxLength: 19, pattern: ^(0|[1-9]\d*)$

      - `currency: BetaCurrency`

        Uppercase ISO-4217 currency code. `USD` is the only currency currently supported; the accepted set is closed and grows only when a new currency is priced.

- `next_page: optional string or null`

  Opaque cursor for the next page. Null when no more results.

### Example

```bash
curl https://api.anthropic.com/v1/deployments \
    -H 'anthropic-version: 2026-10-21' \
    -H 'anthropic-beta: managed-agents-2026-04-01' \
    -H "Authorization: Bearer $ANTHROPIC_API_KEY"
```

#### Response (200)

```json
{
  "data": [
    {
      "id": "depl_011CZkZcDH3vPqd7xnEfwTai",
      "agent": {
        "id": "agent_011CZkYpogX7uDKUyvBTophP",
        "type": "agent",
        "version": 1
      },
      "archived_at": null,
      "async_tools": {
        "type": "disabled"
      },
      "created_at": "2026-03-15T10:00:00Z",
      "description": "Compiles yesterday's orders into a report every weekday morning.",
      "environment_id": "env_011CZkZ9X2dpNyB7HsEFoRfW",
      "initial_events": [
        {
          "content": [
            {
              "text": "Compile yesterday's orders into report.md.",
              "type": "text"
            }
          ],
          "type": "user.message"
        }
      ],
      "metadata": {},
      "name": "Daily order report",
      "paused_reason": null,
      "resources": [],
      "schedule": {
        "expression": "0 9 * * 1-5",
        "timezone": "America/Los_Angeles",
        "type": "cron",
        "last_run_at": "2026-03-16T16:00:09Z",
        "upcoming_runs_at": [
          "2026-03-17T16:00:00Z",
          "2026-03-18T16:00:00Z"
        ]
      },
      "status": "active",
      "type": "deployment",
      "updated_at": "2026-03-15T10:00:00Z",
      "vault_ids": [
        "vlt_011CZkZDLs7fYzm1hXNPeRjv"
      ],
      "budget": {
        "max_list_cost": {
          "amount": "2500",
          "currency": "USD"
        },
        "type": "limit"
      }
    }
  ],
  "next_page": "page_MjAyNS0wNS0xNFQwMDowMDowMFo="
}
```

### Example (Claude Platform on AWS)

```bash
curl https://aws-external-anthropic.$AWS_REGION.api.aws/v1/deployments \
    -H 'anthropic-version: 2026-10-21' \
    -H 'anthropic-beta: managed-agents-2026-04-01' \
    --aws-sigv4 "aws:amz:$AWS_REGION:aws-external-anthropic" \
    --user "$AWS_ACCESS_KEY_ID:$AWS_SECRET_ACCESS_KEY" \
    -H "x-amz-security-token: $AWS_SESSION_TOKEN" \
    -H "anthropic-workspace-id: $ANTHROPIC_AWS_WORKSPACE_ID"
```

### Example (Google Cloud, Anthropic managed)

```bash
curl https://claude.googleapis.com/v1/projects/$ANTHROPIC_GOOGLE_CLOUD_PROJECT/locations/global/workspaces/$ANTHROPIC_GOOGLE_CLOUD_WORKSPACE_ID/invoke/v1/deployments \
    -H 'anthropic-version: 2026-10-21' \
    -H 'anthropic-beta: managed-agents-2026-04-01' \
    -H "Authorization: Bearer $(gcloud auth application-default print-access-token)"
```

## Get Deployment

**GET** `/v1/deployments/{deployment_id}`

Get Deployment

### Path parameters

- `deployment_id: string`

  Unique identifier of the deployment.

### Headers

- `"anthropic-version": optional string`

  The version of the Claude API you want to use.

  Read more about versioning and our version history [here](https://platform.claude.com/docs/en/api/versioning?sdk=http).

- `"anthropic-beta": optional array of AnthropicBeta`

  This endpoint is in beta: requests must send `managed-agents-2026-04-01` in this header.

  - `string`

  - `"computer-use-2024-10-22"`

  - `"computer-use-2025-01-24"`

  - `"output-128k-2025-02-19"`

  - `"mcp-client-2025-04-04"`

  - `"mcp-client-2025-11-20"`

  - `"dev-full-thinking-2025-05-14"`

  - `"interleaved-thinking-2025-05-14"`

  - `"code-execution-2025-05-22"`

  - `"context-1m-2025-08-07"`

  - `"context-management-2025-06-27"`

  - `"model-context-window-exceeded-2025-08-26"`

  - `"fast-mode-2026-02-01"`

  - `"output-300k-2026-03-24"`

  - `"user-profiles-2026-03-24"`

  - `"user-profiles-2026-08-18"`

  - `"user-profiles-2026-09-04"`

  - `"advisor-tool-2026-03-01"`

  - `"managed-agents-2026-04-01"`

  - `"dreaming-2026-04-21"`

  - `"thinking-token-count-2026-05-13"`

  - `"server-side-fallback-2026-06-01"`

  - `"server-side-fallback-2026-07-01"`

  - `"fallback-credit-2026-06-01"`

  - `"fallback-credit-2026-07-01"`

  - `"agent-memory-2026-07-22"`

  - `"mid-conversation-tool-changes-2026-07-01"`

  - `"compact-2026-01-12"`

  - `"computer-use-2025-11-24"`

  - `"mcp-tunnels-2026-06-22"`

  - `"structured-outputs-2025-11-13"`

  - `"task-budgets-2026-03-13"`

  - `"thinking-display-updates-2026-08-18"`

  - `"mid-conversation-output-config-2026-07-01"`

  - `"thinking-binding-controls-2026-08-01"`

  - `"mid-conversation-system-clear-at-2026-08-21"`

  - `"compact-2026-09-04"`

  - `"inline-tools-2026-09-15"`

  - `"mcp-client-2026-09-15"`

  - `"ce-plugins-2026-09-01"`

  - `"spend-limit-reads-2026-09-26"`

  - `"telemetry-destinations-2026-08-11"`

  - `"webhooks-2026-10-07"`

  - `"admin-user-sign-out-2026-10-08"`

  - `"message-threads-2026-08-12"`

  - `"analytics-usage-cost-2026-08-24"`

  - `"experimental-claude-tag-2026-10-21"`

  - `"admin-ip-allowlist-2026-10-22"`

  - `"ce-claude-code-managed-settings-2026-10-06"`

  - `"ce-connectors-2026-09-16"`

  - `"ce-project-tags-2026-10-09"`

  - `"efs-2026-10-01"`

  - `"google-managed-data-controls-2026-09-01"`

  - `"mcp-client-2026-11-21"`

  - `"platform-efs-attestation-2026-11-05"`

  - `"resumption-2026-10-08"`

  - `"thinking-display-titles-2026-12-01"`

  - `"user-profiles-billing-2026-10-01"`

- `"anthropic-workspace-id": optional string`

  Optional header to select the Workspace for this request. The value is a Workspace ID (for example, `wrkspc_011CZkZaBF1tNoB5wlCeusgy`).

  Only needed for credentials that can act on more than one Workspace. A credential that belongs to a specific Workspace may omit it; if sent, it must match that Workspace.

### Returns

- `BetaManagedAgentsDeployment object`

  A deployment is a configured instance of an agent — it binds the agent to everything needed to run it autonomously: an environment, credentials, initial events, and an optional schedule.

  - `type: "deployment"`

  - `id: string`

    Unique identifier for this deployment.

  - `agent: BetaManagedAgentsAgentReference`

    Reference to the agent this deployment runs, resolved to a concrete version.

    - `type: "agent"`

    - `id: string`

    - `version: number`

      format: int32

  - `archived_at: string or null`

    Time the deployment was archived. Null if not archived.

    format: date-time

  - `async_tools: BetaManagedAgentsSessionAsyncTools`

    Whether the agent can keep working and respond to messages while its tool calls run. Applies to each session created from this deployment.

    - `BetaManagedAgentsSessionAsyncToolsEnabled object`

      The agent can keep working while its tool calls run.

      - `type: "enabled"`

    - `BetaManagedAgentsSessionAsyncToolsDisabled object`

      The agent waits for the results of its tool calls before resuming work.

      - `type: "disabled"`

  - `created_at: string`

    Time the deployment was created.

    format: date-time

  - `description: string or null`

    Description of what the deployment does.

  - `environment_id: string`

    ID of the `environment` where sessions run.

  - `initial_events: array of BetaManagedAgentsDeploymentInitialEvent`

    Events sent to each session immediately after creation.

    - `BetaManagedAgentsDeploymentUserMessageEvent object`

      A user message sent to the session.

      - `type: "user.message"`

      - `content: array of BetaManagedAgentsTextBlock or BetaManagedAgentsImageBlock or BetaManagedAgentsDocumentBlock or BetaManagedAgentsRedactedBlock`

        Array of content blocks for the user message.

        - `BetaManagedAgentsTextBlock object`

          Regular text content.

          - `type: "text"`

          - `text: string`

            The text content.

            minLength: 1

        - `BetaManagedAgentsImageBlock object`

          Image content specified directly as base64 data or as a reference via a URL.

          - `type: "image"`

          - `source: BetaManagedAgentsBase64ImageSource or BetaManagedAgentsURLImageSource or BetaManagedAgentsFileImageSource`

            The source of the image data.

            - `BetaManagedAgentsBase64ImageSource object`

              Base64-encoded image data.

              - `type: "base64"`

              - `data: string`

                Base64-encoded image data.

                minLength: 1

              - `media_type: string`

                MIME type of the image (e.g., "image/png", "image/jpeg", "image/gif", "image/webp").

                minLength: 1

            - `BetaManagedAgentsURLImageSource object`

              Image referenced by URL.

              - `type: "url"`

              - `url: string`

                URL of the image to fetch.

                minLength: 1

            - `BetaManagedAgentsFileImageSource object`

              Image referenced by file ID.

              - `type: "file"`

              - `file_id: string`

                ID of a previously uploaded file.

                minLength: 1

        - `BetaManagedAgentsDocumentBlock object`

          Document content, either specified directly as base64 data, as text, or as a reference via a URL.

          - `type: "document"`

          - `source: BetaManagedAgentsBase64DocumentSource or BetaManagedAgentsPlainTextDocumentSource or BetaManagedAgentsURLDocumentSource or BetaManagedAgentsFileDocumentSource`

            The source of the document data.

            - `BetaManagedAgentsBase64DocumentSource object`

              Base64-encoded document data.

              - `type: "base64"`

              - `data: string`

                Base64-encoded document data.

                minLength: 1

              - `media_type: string`

                MIME type of the document (e.g., "application/pdf").

                minLength: 1

            - `BetaManagedAgentsPlainTextDocumentSource object`

              Plain text document content.

              - `type: "text"`

              - `data: string`

                The plain text content.

                minLength: 1

              - `media_type: "text/plain"`

                MIME type of the text content. Must be "text/plain".

            - `BetaManagedAgentsURLDocumentSource object`

              Document referenced by URL.

              - `type: "url"`

              - `url: string`

                URL of the document to fetch.

                minLength: 1

            - `BetaManagedAgentsFileDocumentSource object`

              Document referenced by file ID.

              - `type: "file"`

              - `file_id: string`

                ID of a previously uploaded file.

                minLength: 1

          - `context: optional string or null`

            Additional context about the document for the model.

          - `title: optional string or null`

            The title of the document.

        - `BetaManagedAgentsRedactedBlock object`

          Placeholder for content withheld by Anthropic model policy.

          - `type: "redacted"`

    - `BetaManagedAgentsDeploymentUserDefineOutcomeEvent object`

      An outcome the agent should work toward. The agent begins work on receipt.

      - `type: "user.define_outcome"`

      - `description: string`

        What the agent should produce. This is the task specification.

      - `rubric: BetaManagedAgentsFileRubric or BetaManagedAgentsTextRubric`

        How to grade the outcome. Text or file reference.

        - `BetaManagedAgentsFileRubric object`

          Rubric referenced by a file uploaded via the Files API.

          - `type: "file"`

          - `file_id: string`

            ID of the rubric file.

        - `BetaManagedAgentsTextRubric object`

          Rubric content provided inline as text.

          - `type: "text"`

          - `content: string`

            Rubric content. Plain text or markdown — the grader treats it as freeform text.

      - `max_iterations: optional number or null`

        Eval→revision cycles before giving up. Default 3, max 20.

        format: int32

    - `BetaManagedAgentsDeploymentSystemMessageEvent object`

      Privileged context for the accompanying turn and all subsequent turns, appended to the session's system context as a `role: "system"` turn rather than replacing the top-level system prompt.

      - `type: "system.message"`

      - `content: array of BetaManagedAgentsSystemContentBlock`

        System content blocks to append. Text-only.

        - `type: "text"`

        - `text: string`

          The text content.

          minLength: 1

  - `metadata: map[string]`

    Arbitrary key-value metadata. Maximum 16 pairs.

  - `name: string`

    Human-readable name.

  - `paused_reason: BetaManagedAgentsDeploymentPausedReason or null`

    Why the deployment is `paused`. Non-null exactly when `status` is `paused`; null otherwise.

    - `BetaManagedAgentsManualDeploymentPausedReason object`

      The caller invoked the pause endpoint on the deployment.

      - `type: "manual"`

    - `BetaManagedAgentsErrorDeploymentPausedReason object`

      A scheduled fire recorded a failed run whose error auto-pauses the deployment.

      - `type: "error"`

      - `error: BetaManagedAgentsDeploymentPausedReasonErrorObject`

        The failed run's error.

        - `BetaManagedAgentsEnvironmentArchivedDeploymentPausedReasonErrorObject object`

          The deployment's environment was archived.

          - `type: "environment_archived_error"`

        - `BetaManagedAgentsAgentArchivedDeploymentPausedReasonErrorObject object`

          The deployment's agent was archived.

          - `type: "agent_archived_error"`

        - `BetaManagedAgentsEnvironmentNotFoundDeploymentPausedReasonErrorObject object`

          The deployment's environment no longer exists.

          - `type: "environment_not_found_error"`

        - `BetaManagedAgentsVaultNotFoundDeploymentPausedReasonErrorObject object`

          A vault referenced by the deployment no longer exists.

          - `type: "vault_not_found_error"`

        - `BetaManagedAgentsFileNotFoundDeploymentPausedReasonErrorObject object`

          A file resource referenced by the deployment no longer exists.

          - `type: "file_not_found_error"`

        - `BetaManagedAgentsSessionResourceNotFoundDeploymentPausedReasonErrorObject object`

          A referenced resource no longer exists and its kind was not reported.

          - `type: "session_resource_not_found_error"`

        - `BetaManagedAgentsWorkspaceArchivedDeploymentPausedReasonErrorObject object`

          The deployment's workspace was archived.

          - `type: "workspace_archived_error"`

        - `BetaManagedAgentsOrganizationDisabledDeploymentPausedReasonErrorObject object`

          The deployment's organization is disabled.

          - `type: "organization_disabled_error"`

        - `BetaManagedAgentsMemoryStoreArchivedDeploymentPausedReasonErrorObject object`

          A memory store referenced by the deployment is archived.

          - `type: "memory_store_archived_error"`

        - `BetaManagedAgentsSkillNotFoundDeploymentPausedReasonErrorObject object`

          A skill referenced by the deployment's agent no longer exists.

          - `type: "skill_not_found_error"`

        - `BetaManagedAgentsVaultArchivedDeploymentPausedReasonErrorObject object`

          A vault referenced by the deployment is archived.

          - `type: "vault_archived_error"`

        - `BetaManagedAgentsUnknownDeploymentPausedReasonErrorObject object`

          An unrecognized error auto-paused the deployment. A fallback variant; matches a run whose `error.type` is `unknown_error`.

          - `type: "unknown_error"`

        - `BetaManagedAgentsSelfHostedResourcesUnsupportedDeploymentPausedReasonErrorObject object`

          The deployment configures resources, but its environment is self-hosted and cannot mount them.

          - `type: "self_hosted_resources_unsupported_error"`

        - `BetaManagedAgentsMCPEgressBlockedDeploymentPausedReasonErrorObject object`

          An MCP server host used by the deployment's agent is blocked by the environment's network policy.

          - `type: "mcp_egress_blocked_error"`

  - `resources: array of BetaManagedAgentsSessionResourceConfig`

    Resources attached to sessions created from this deployment. Echoes the input minus write-only credentials.

    - `BetaManagedAgentsGitHubRepositoryResourceConfig object`

      A GitHub repository mounted into each session's container. The authorization token is write-only and never returned.

      - `type: "github_repository"`

      - `url: string`

        Github URL of the repository

      - `checkout: optional BetaManagedAgentsBranchCheckout or BetaManagedAgentsCommitCheckout or null`

        Branch or commit to check out. Defaults to the repository's default branch.

        - `BetaManagedAgentsBranchCheckout object`

          - `type: "branch"`

          - `name: string`

            Branch name to check out.

            minLength: 1, maxLength: 255

        - `BetaManagedAgentsCommitCheckout object`

          - `type: "commit"`

          - `sha: string`

            Full commit SHA to check out.

            minLength: 7, maxLength: 64, pattern: ^[0-9a-fA-F]+$

      - `mount_path: optional string or null`

        Mount path in the container. Defaults to `/workspace/<repo-name>`.

    - `BetaManagedAgentsFileResourceConfig object`

      A file mounted into each session's container.

      - `type: "file"`

      - `file_id: string`

        ID of a previously uploaded file.

      - `mount_path: optional string or null`

        Mount path in the container. Defaults to `/mnt/session/uploads/<file_id>`.

    - `BetaManagedAgentsMemoryStoreResourceConfig object`

      A memory store attached to each session created from this deployment.

      - `type: "memory_store"`

      - `memory_store_id: string`

        The memory store ID (memstore_...). Must belong to the caller's organization and workspace.

      - `access: optional "read_write" or "read_only" or null`

        Access mode for the mounted store. Defaults to `read_write`. `read_only` mounts the store as a read-only filesystem.

        - `"read_write"`

        - `"read_only"`

      - `instructions: optional string or null`

        Per-attachment guidance for the agent on how to use this store. Rendered into the memory section of the system prompt. Max 4096 chars.

  - `schedule: BetaManagedAgentsSchedule or null`

    Recurring cron schedule. Presence enables scheduled execution; null means manual-only. Includes computed timestamps (next fire times, last run) on the cron variant.

    - `type: "cron"`

    - `expression: string`

      5-field POSIX cron expression: minute hour day-of-month month day-of-week (e.g., "0 9 * * 1-5" for weekdays at 9am). Day-of-week is 0-7 where 0 and 7 both mean Sunday. Extended cron syntax - seconds or year fields, and the special characters L, W, #, and ? - is not supported, nor are predefined shortcuts (@daily).

      minLength: 1, maxLength: 256

    - `timezone: string`

      IANA timezone identifier (e.g., "America/Los_Angeles", "UTC").

      minLength: 1

    - `last_run_at: optional string or null`

      Time the most recent scheduled run actually started. Null until one completes; preserved after the deployment is archived. Manual runs do not update this.

      format: date-time

    - `upcoming_runs_at: optional array of string`

      Up to 5 timestamps of upcoming cron occurrences. Non-empty for active and paused deployments (reflects what the schedule would do if unpaused); empty once the deployment is archived (`archived_at` set). Each fire is offset by a small per-schedule jitter, so a run will actually start at or shortly after its listed time.

  - `status: BetaManagedAgentsDeploymentStatus`

    Computed status of the deployment: `active` or `paused`. Archived deployments report `active` with `archived_at` set.

    - `"active"`

      The deployment is active and can run sessions. Archived deployments also report this status; check `archived_at` to distinguish them.

    - `"paused"`

      The deployment is paused. Autonomous triggers are suppressed; manual runs are still permitted.

  - `updated_at: string`

    Time the deployment was last updated.

    format: date-time

  - `vault_ids: array of string`

    Vault IDs supplying stored credentials for sessions created from this deployment.

  - `budget: optional BetaManagedAgentsBudgetLimit or null`

    Spend ceiling stamped onto each session created from this deployment. Absent when no budget is set.

    - `type: "limit"`

    - `max_list_cost: BetaMonetaryAmount`

      Maximum list cost the session may accrue. List price is used regardless of any negotiated discount, so the cap fires at or before the actual charge.

      - `amount: string`

        Amount in minor units of the currency, as an integer decimal string with no leading zeros: "2500" is $25.00 and "50" is fifty cents. A string rather than a number so no float rounding is ever applied.

        maxLength: 19, pattern: ^(0|[1-9]\d*)$

      - `currency: BetaCurrency`

        Uppercase ISO-4217 currency code. `USD` is the only currency currently supported; the accepted set is closed and grows only when a new currency is priced.

### Example

```bash
curl https://api.anthropic.com/v1/deployments/$DEPLOYMENT_ID \
    -H 'anthropic-version: 2026-10-21' \
    -H 'anthropic-beta: managed-agents-2026-04-01' \
    -H "Authorization: Bearer $ANTHROPIC_API_KEY"
```

#### Response (200)

```json
{
  "id": "depl_011CZkZcDH3vPqd7xnEfwTai",
  "agent": {
    "id": "agent_011CZkYpogX7uDKUyvBTophP",
    "type": "agent",
    "version": 1
  },
  "archived_at": null,
  "async_tools": {
    "type": "disabled"
  },
  "created_at": "2026-03-15T10:00:00Z",
  "description": "Compiles yesterday's orders into a report every weekday morning.",
  "environment_id": "env_011CZkZ9X2dpNyB7HsEFoRfW",
  "initial_events": [
    {
      "content": [
        {
          "text": "Compile yesterday's orders into report.md.",
          "type": "text"
        }
      ],
      "type": "user.message"
    }
  ],
  "metadata": {},
  "name": "Daily order report",
  "paused_reason": null,
  "resources": [],
  "schedule": {
    "expression": "0 9 * * 1-5",
    "timezone": "America/Los_Angeles",
    "type": "cron",
    "last_run_at": "2026-03-16T16:00:09Z",
    "upcoming_runs_at": [
      "2026-03-17T16:00:00Z",
      "2026-03-18T16:00:00Z"
    ]
  },
  "status": "active",
  "type": "deployment",
  "updated_at": "2026-03-15T10:00:00Z",
  "vault_ids": [
    "vlt_011CZkZDLs7fYzm1hXNPeRjv"
  ],
  "budget": {
    "max_list_cost": {
      "amount": "2500",
      "currency": "USD"
    },
    "type": "limit"
  }
}
```

### Example (Claude Platform on AWS)

```bash
curl https://aws-external-anthropic.$AWS_REGION.api.aws/v1/deployments/$DEPLOYMENT_ID \
    -H 'anthropic-version: 2026-10-21' \
    -H 'anthropic-beta: managed-agents-2026-04-01' \
    --aws-sigv4 "aws:amz:$AWS_REGION:aws-external-anthropic" \
    --user "$AWS_ACCESS_KEY_ID:$AWS_SECRET_ACCESS_KEY" \
    -H "x-amz-security-token: $AWS_SESSION_TOKEN" \
    -H "anthropic-workspace-id: $ANTHROPIC_AWS_WORKSPACE_ID"
```

### Example (Google Cloud, Anthropic managed)

```bash
curl https://claude.googleapis.com/v1/projects/$ANTHROPIC_GOOGLE_CLOUD_PROJECT/locations/global/workspaces/$ANTHROPIC_GOOGLE_CLOUD_WORKSPACE_ID/invoke/v1/deployments/$DEPLOYMENT_ID \
    -H 'anthropic-version: 2026-10-21' \
    -H 'anthropic-beta: managed-agents-2026-04-01' \
    -H "Authorization: Bearer $(gcloud auth application-default print-access-token)"
```

## Update Deployment

**POST** `/v1/deployments/{deployment_id}`

Update Deployment

### Path parameters

- `deployment_id: string`

  Unique identifier of the deployment to update.

### Headers

- `"anthropic-version": optional string`

  The version of the Claude API you want to use.

  Read more about versioning and our version history [here](https://platform.claude.com/docs/en/api/versioning?sdk=http).

- `"anthropic-beta": optional array of AnthropicBeta`

  This endpoint is in beta: requests must send `managed-agents-2026-04-01` in this header.

  - `string`

  - `"computer-use-2024-10-22"`

  - `"computer-use-2025-01-24"`

  - `"output-128k-2025-02-19"`

  - `"mcp-client-2025-04-04"`

  - `"mcp-client-2025-11-20"`

  - `"dev-full-thinking-2025-05-14"`

  - `"interleaved-thinking-2025-05-14"`

  - `"code-execution-2025-05-22"`

  - `"context-1m-2025-08-07"`

  - `"context-management-2025-06-27"`

  - `"model-context-window-exceeded-2025-08-26"`

  - `"fast-mode-2026-02-01"`

  - `"output-300k-2026-03-24"`

  - `"user-profiles-2026-03-24"`

  - `"user-profiles-2026-08-18"`

  - `"user-profiles-2026-09-04"`

  - `"advisor-tool-2026-03-01"`

  - `"managed-agents-2026-04-01"`

  - `"dreaming-2026-04-21"`

  - `"thinking-token-count-2026-05-13"`

  - `"server-side-fallback-2026-06-01"`

  - `"server-side-fallback-2026-07-01"`

  - `"fallback-credit-2026-06-01"`

  - `"fallback-credit-2026-07-01"`

  - `"agent-memory-2026-07-22"`

  - `"mid-conversation-tool-changes-2026-07-01"`

  - `"compact-2026-01-12"`

  - `"computer-use-2025-11-24"`

  - `"mcp-tunnels-2026-06-22"`

  - `"structured-outputs-2025-11-13"`

  - `"task-budgets-2026-03-13"`

  - `"thinking-display-updates-2026-08-18"`

  - `"mid-conversation-output-config-2026-07-01"`

  - `"thinking-binding-controls-2026-08-01"`

  - `"mid-conversation-system-clear-at-2026-08-21"`

  - `"compact-2026-09-04"`

  - `"inline-tools-2026-09-15"`

  - `"mcp-client-2026-09-15"`

  - `"ce-plugins-2026-09-01"`

  - `"spend-limit-reads-2026-09-26"`

  - `"telemetry-destinations-2026-08-11"`

  - `"webhooks-2026-10-07"`

  - `"admin-user-sign-out-2026-10-08"`

  - `"message-threads-2026-08-12"`

  - `"analytics-usage-cost-2026-08-24"`

  - `"experimental-claude-tag-2026-10-21"`

  - `"admin-ip-allowlist-2026-10-22"`

  - `"ce-claude-code-managed-settings-2026-10-06"`

  - `"ce-connectors-2026-09-16"`

  - `"ce-project-tags-2026-10-09"`

  - `"efs-2026-10-01"`

  - `"google-managed-data-controls-2026-09-01"`

  - `"mcp-client-2026-11-21"`

  - `"platform-efs-attestation-2026-11-05"`

  - `"resumption-2026-10-08"`

  - `"thinking-display-titles-2026-12-01"`

  - `"user-profiles-billing-2026-10-01"`

- `"anthropic-workspace-id": optional string`

  Optional header to select the Workspace for this request. The value is a Workspace ID (for example, `wrkspc_011CZkZaBF1tNoB5wlCeusgy`).

  Only needed for credentials that can act on more than one Workspace. A credential that belongs to a specific Workspace may omit it; if sent, it must match that Workspace.

### Body parameters

- `agent: optional string or BetaManagedAgentsAgentParams`

  Agent to deploy. Accepts the `agent` ID string, which re-pins to the latest version, or an `agent` object with both id and version specified. Omit to preserve. Cannot be cleared.

  - `string`

  - `BetaManagedAgentsAgentParams object`

    Specification for an Agent. Provide a specific `version` or use the short-form `agent="agent_id"` for the most recent version

    - `type: "agent"`

    - `id: string`

      The `agent` ID.

      minLength: 1, maxLength: 128

    - `version: optional number`

      The specific `agent` version to use. Omit to use the latest version. Must be at least 1 if specified.

      format: int32

- `async_tools: optional BetaManagedAgentsSessionAsyncToolsParams`

  Whether the agent in future sessions can keep working and respond to messages while its tool calls run. With `enabled`, the request gets a 400 if a model that the agent can use does not support async tools. Omit to preserve; cannot be null. Applies from the next run.

  - `BetaManagedAgentsSessionAsyncToolsEnabledParams object`

    The agent can keep working while its tool calls run.

    - `type: "enabled"`

  - `BetaManagedAgentsSessionAsyncToolsDisabledParams object`

    The agent waits for the results of its tool calls before resuming work.

    - `type: "disabled"`

- `budget: optional BetaManagedAgentsBudgetLimit or null`

  Spend ceiling for future sessions. Full replacement. Omit to preserve; send null to clear (sessions created afterwards are uncapped). The deployment agent's model must have a public list price, or the request is rejected; a multiagent roster is re-validated in full when each fire copies the cap, which fails closed the same way.

  - `type: "limit"`

  - `max_list_cost: BetaMonetaryAmount`

    Maximum list cost the session may accrue. List price is used regardless of any negotiated discount, so the cap fires at or before the actual charge.

    - `amount: string`

      Amount in minor units of the currency, as an integer decimal string with no leading zeros: "2500" is $25.00 and "50" is fifty cents. A string rather than a number so no float rounding is ever applied.

      maxLength: 19, pattern: ^(0|[1-9]\d*)$

    - `currency: BetaCurrency`

      Uppercase ISO-4217 currency code. `USD` is the only currency currently supported; the accepted set is closed and grows only when a new currency is priced.

- `description: optional string or null`

  Description. Omit to preserve; send empty string or null to clear.

  maxLength: 2048

- `environment_id: optional string`

  ID of the `environment` where sessions run. Omit to preserve. Cannot be cleared.

  maxLength: 128

- `initial_events: optional array of BetaManagedAgentsDeploymentInitialEventParams`

  Initial events. Full replacement. Omit to preserve. Cannot be cleared. At least 1, maximum 50.

  - `BetaManagedAgentsUserMessageEventParams object`

    Parameters for sending a user message to the session.

    - `type: "user.message"`

    - `content: array of BetaManagedAgentsTextBlock or BetaManagedAgentsImageBlock or BetaManagedAgentsDocumentBlock or BetaManagedAgentsRedactedBlock`

      Array of content blocks for the user message.

      - `BetaManagedAgentsTextBlock object`

        Regular text content.

        - `type: "text"`

        - `text: string`

          The text content.

          minLength: 1

      - `BetaManagedAgentsImageBlock object`

        Image content specified directly as base64 data or as a reference via a URL.

        - `type: "image"`

        - `source: BetaManagedAgentsBase64ImageSource or BetaManagedAgentsURLImageSource or BetaManagedAgentsFileImageSource`

          The source of the image data.

          - `BetaManagedAgentsBase64ImageSource object`

            Base64-encoded image data.

            - `type: "base64"`

            - `data: string`

              Base64-encoded image data.

              minLength: 1

            - `media_type: string`

              MIME type of the image (e.g., "image/png", "image/jpeg", "image/gif", "image/webp").

              minLength: 1

          - `BetaManagedAgentsURLImageSource object`

            Image referenced by URL.

            - `type: "url"`

            - `url: string`

              URL of the image to fetch.

              minLength: 1

          - `BetaManagedAgentsFileImageSource object`

            Image referenced by file ID.

            - `type: "file"`

            - `file_id: string`

              ID of a previously uploaded file.

              minLength: 1

      - `BetaManagedAgentsDocumentBlock object`

        Document content, either specified directly as base64 data, as text, or as a reference via a URL.

        - `type: "document"`

        - `source: BetaManagedAgentsBase64DocumentSource or BetaManagedAgentsPlainTextDocumentSource or BetaManagedAgentsURLDocumentSource or BetaManagedAgentsFileDocumentSource`

          The source of the document data.

          - `BetaManagedAgentsBase64DocumentSource object`

            Base64-encoded document data.

            - `type: "base64"`

            - `data: string`

              Base64-encoded document data.

              minLength: 1

            - `media_type: string`

              MIME type of the document (e.g., "application/pdf").

              minLength: 1

          - `BetaManagedAgentsPlainTextDocumentSource object`

            Plain text document content.

            - `type: "text"`

            - `data: string`

              The plain text content.

              minLength: 1

            - `media_type: "text/plain"`

              MIME type of the text content. Must be "text/plain".

          - `BetaManagedAgentsURLDocumentSource object`

            Document referenced by URL.

            - `type: "url"`

            - `url: string`

              URL of the document to fetch.

              minLength: 1

          - `BetaManagedAgentsFileDocumentSource object`

            Document referenced by file ID.

            - `type: "file"`

            - `file_id: string`

              ID of a previously uploaded file.

              minLength: 1

        - `context: optional string or null`

          Additional context about the document for the model.

        - `title: optional string or null`

          The title of the document.

      - `BetaManagedAgentsRedactedBlock object`

        Placeholder for content withheld by Anthropic model policy.

        - `type: "redacted"`

  - `BetaManagedAgentsUserDefineOutcomeEventParams object`

    Parameters for defining an outcome the agent should work toward. The agent begins work on receipt.

    - `type: "user.define_outcome"`

    - `description: string`

      What the agent should produce. This is the task specification.

    - `rubric: BetaManagedAgentsFileRubricParams or BetaManagedAgentsTextRubricParams`

      How to grade the outcome. Text or file reference.

      - `BetaManagedAgentsFileRubricParams object`

        Rubric referenced by a file uploaded via the Files API.

        - `type: "file"`

        - `file_id: string`

          ID of the rubric file.

      - `BetaManagedAgentsTextRubricParams object`

        Rubric content provided inline as text.

        - `type: "text"`

        - `content: string`

          Rubric content. Plain text or markdown — the grader treats it as freeform text. Maximum 262144 characters.

          maxLength: 262144

    - `max_iterations: optional number or null`

      Eval→revision cycles before giving up. Default 3, max 20.

      format: int32

  - `BetaManagedAgentsSystemMessageEventParams object`

    Privileged context for the accompanying turn and all subsequent turns, appended to the session's system context as a `role: "system"` turn rather than replacing the top-level system prompt. At most one per request: it must be the final event and immediately follow the `user.message`, `user.tool_result`, or `user.custom_tool_result` it accompanies. Only supported on models that accept mid-conversation system messages.

    - `type: "system.message"`

    - `content: array of BetaManagedAgentsSystemContentBlock`

      System content blocks to append. Text-only.

      - `type: "text"`

      - `text: string`

        The text content.

        minLength: 1

- `metadata: optional map[string] or null`

  Metadata patch. Set a key to a string to upsert it, or to null to delete it. Omit the field to preserve. The stored bag is limited to 16 keys (up to 64 chars each) with values up to 512 chars.

- `name: optional string`

  Human-readable name. Must be non-empty. Omit to preserve. Cannot be cleared.

  maxLength: 256

- `resources: optional array of BetaManagedAgentsGitHubRepositoryResourceParams or BetaManagedAgentsFileResourceParams or BetaManagedAgentsMemoryStoreResourceParam or null`

  Session resources. Full replacement. Omit to preserve; send empty array or null to clear. Maximum 500.

  - `BetaManagedAgentsGitHubRepositoryResourceParams object`

    Mount a GitHub repository into the session's container.

    - `type: "github_repository"`

    - `url: string`

      Github URL of the repository

      minLength: 1, maxLength: 2048

    - `authorization_token: optional string`

      GitHub authorization token used to clone the repository. Required for private repositories; optional for public ones.

      minLength: 1, maxLength: 4096

    - `checkout: optional BetaManagedAgentsBranchCheckout or BetaManagedAgentsCommitCheckout or null`

      Branch or commit to check out. Defaults to the repository's default branch.

      - `BetaManagedAgentsBranchCheckout object`

        - `type: "branch"`

        - `name: string`

          Branch name to check out.

          minLength: 1, maxLength: 255

      - `BetaManagedAgentsCommitCheckout object`

        - `type: "commit"`

        - `sha: string`

          Full commit SHA to check out.

          minLength: 7, maxLength: 64, pattern: ^[0-9a-fA-F]+$

    - `mount_path: optional string or null`

      Mount path in the container. Defaults to `/workspace/<repo-name>`.

      minLength: 1, maxLength: 4096

  - `BetaManagedAgentsFileResourceParams object`

    Mount a file uploaded via the Files API into the session.

    - `type: "file"`

    - `file_id: string`

      ID of a previously uploaded file.

      minLength: 1, maxLength: 128

    - `mount_path: optional string or null`

      Mount path in the container. Defaults to `/mnt/session/uploads/<file_id>`.

      minLength: 1, maxLength: 4096

  - `BetaManagedAgentsMemoryStoreResourceParam object`

    Parameters for attaching a memory store to an agent session.

    - `type: "memory_store"`

    - `memory_store_id: string`

      The memory store ID (memstore_...). Must belong to the caller's organization and workspace.

      pattern: ^memstore_[a-zA-Z0-9_]+$

    - `access: optional "read_write" or "read_only" or null`

      Access mode for the mounted store. Defaults to read_write. read_only mounts the store as a read-only filesystem.

      - `"read_write"`

      - `"read_only"`

    - `instructions: optional string or null`

      Per-attachment guidance for the agent on how to use this store. Rendered into the memory section of the system prompt. Max 4096 chars.

      maxLength: 4096

- `schedule: optional BetaManagedAgentsScheduleParams or null`

  Cron schedule. Full replacement. Omit to preserve; send null to clear (revert to manual-only).

  - `type: "cron"`

  - `expression: string`

    5-field POSIX cron expression: minute hour day-of-month month day-of-week (e.g., "0 9 * * 1-5" for weekdays at 9am). Day-of-week is 0-7 where 0 and 7 both mean Sunday. Extended cron syntax - seconds or year fields, and the special characters L, W, #, and ? - is not supported, nor are predefined shortcuts (@daily).

    minLength: 1, maxLength: 256

  - `timezone: string`

    Required. IANA timezone identifier (e.g., "America/Los_Angeles", "UTC"). Validated against the IANA timezone database.

    minLength: 1

- `vault_ids: optional array of string or null`

  Vault IDs. Full replacement. Omit to preserve; send empty array or null to clear. Maximum 50.

### Returns

- `BetaManagedAgentsDeployment object`

  A deployment is a configured instance of an agent — it binds the agent to everything needed to run it autonomously: an environment, credentials, initial events, and an optional schedule.

  - `type: "deployment"`

  - `id: string`

    Unique identifier for this deployment.

  - `agent: BetaManagedAgentsAgentReference`

    Reference to the agent this deployment runs, resolved to a concrete version.

    - `type: "agent"`

    - `id: string`

    - `version: number`

      format: int32

  - `archived_at: string or null`

    Time the deployment was archived. Null if not archived.

    format: date-time

  - `async_tools: BetaManagedAgentsSessionAsyncTools`

    Whether the agent can keep working and respond to messages while its tool calls run. Applies to each session created from this deployment.

    - `BetaManagedAgentsSessionAsyncToolsEnabled object`

      The agent can keep working while its tool calls run.

      - `type: "enabled"`

    - `BetaManagedAgentsSessionAsyncToolsDisabled object`

      The agent waits for the results of its tool calls before resuming work.

      - `type: "disabled"`

  - `created_at: string`

    Time the deployment was created.

    format: date-time

  - `description: string or null`

    Description of what the deployment does.

  - `environment_id: string`

    ID of the `environment` where sessions run.

  - `initial_events: array of BetaManagedAgentsDeploymentInitialEvent`

    Events sent to each session immediately after creation.

    - `BetaManagedAgentsDeploymentUserMessageEvent object`

      A user message sent to the session.

      - `type: "user.message"`

      - `content: array of BetaManagedAgentsTextBlock or BetaManagedAgentsImageBlock or BetaManagedAgentsDocumentBlock or BetaManagedAgentsRedactedBlock`

        Array of content blocks for the user message.

        - `BetaManagedAgentsTextBlock object`

          Regular text content.

          - `type: "text"`

          - `text: string`

            The text content.

            minLength: 1

        - `BetaManagedAgentsImageBlock object`

          Image content specified directly as base64 data or as a reference via a URL.

          - `type: "image"`

          - `source: BetaManagedAgentsBase64ImageSource or BetaManagedAgentsURLImageSource or BetaManagedAgentsFileImageSource`

            The source of the image data.

            - `BetaManagedAgentsBase64ImageSource object`

              Base64-encoded image data.

              - `type: "base64"`

              - `data: string`

                Base64-encoded image data.

                minLength: 1

              - `media_type: string`

                MIME type of the image (e.g., "image/png", "image/jpeg", "image/gif", "image/webp").

                minLength: 1

            - `BetaManagedAgentsURLImageSource object`

              Image referenced by URL.

              - `type: "url"`

              - `url: string`

                URL of the image to fetch.

                minLength: 1

            - `BetaManagedAgentsFileImageSource object`

              Image referenced by file ID.

              - `type: "file"`

              - `file_id: string`

                ID of a previously uploaded file.

                minLength: 1

        - `BetaManagedAgentsDocumentBlock object`

          Document content, either specified directly as base64 data, as text, or as a reference via a URL.

          - `type: "document"`

          - `source: BetaManagedAgentsBase64DocumentSource or BetaManagedAgentsPlainTextDocumentSource or BetaManagedAgentsURLDocumentSource or BetaManagedAgentsFileDocumentSource`

            The source of the document data.

            - `BetaManagedAgentsBase64DocumentSource object`

              Base64-encoded document data.

              - `type: "base64"`

              - `data: string`

                Base64-encoded document data.

                minLength: 1

              - `media_type: string`

                MIME type of the document (e.g., "application/pdf").

                minLength: 1

            - `BetaManagedAgentsPlainTextDocumentSource object`

              Plain text document content.

              - `type: "text"`

              - `data: string`

                The plain text content.

                minLength: 1

              - `media_type: "text/plain"`

                MIME type of the text content. Must be "text/plain".

            - `BetaManagedAgentsURLDocumentSource object`

              Document referenced by URL.

              - `type: "url"`

              - `url: string`

                URL of the document to fetch.

                minLength: 1

            - `BetaManagedAgentsFileDocumentSource object`

              Document referenced by file ID.

              - `type: "file"`

              - `file_id: string`

                ID of a previously uploaded file.

                minLength: 1

          - `context: optional string or null`

            Additional context about the document for the model.

          - `title: optional string or null`

            The title of the document.

        - `BetaManagedAgentsRedactedBlock object`

          Placeholder for content withheld by Anthropic model policy.

          - `type: "redacted"`

    - `BetaManagedAgentsDeploymentUserDefineOutcomeEvent object`

      An outcome the agent should work toward. The agent begins work on receipt.

      - `type: "user.define_outcome"`

      - `description: string`

        What the agent should produce. This is the task specification.

      - `rubric: BetaManagedAgentsFileRubric or BetaManagedAgentsTextRubric`

        How to grade the outcome. Text or file reference.

        - `BetaManagedAgentsFileRubric object`

          Rubric referenced by a file uploaded via the Files API.

          - `type: "file"`

          - `file_id: string`

            ID of the rubric file.

        - `BetaManagedAgentsTextRubric object`

          Rubric content provided inline as text.

          - `type: "text"`

          - `content: string`

            Rubric content. Plain text or markdown — the grader treats it as freeform text.

      - `max_iterations: optional number or null`

        Eval→revision cycles before giving up. Default 3, max 20.

        format: int32

    - `BetaManagedAgentsDeploymentSystemMessageEvent object`

      Privileged context for the accompanying turn and all subsequent turns, appended to the session's system context as a `role: "system"` turn rather than replacing the top-level system prompt.

      - `type: "system.message"`

      - `content: array of BetaManagedAgentsSystemContentBlock`

        System content blocks to append. Text-only.

        - `type: "text"`

        - `text: string`

          The text content.

          minLength: 1

  - `metadata: map[string]`

    Arbitrary key-value metadata. Maximum 16 pairs.

  - `name: string`

    Human-readable name.

  - `paused_reason: BetaManagedAgentsDeploymentPausedReason or null`

    Why the deployment is `paused`. Non-null exactly when `status` is `paused`; null otherwise.

    - `BetaManagedAgentsManualDeploymentPausedReason object`

      The caller invoked the pause endpoint on the deployment.

      - `type: "manual"`

    - `BetaManagedAgentsErrorDeploymentPausedReason object`

      A scheduled fire recorded a failed run whose error auto-pauses the deployment.

      - `type: "error"`

      - `error: BetaManagedAgentsDeploymentPausedReasonErrorObject`

        The failed run's error.

        - `BetaManagedAgentsEnvironmentArchivedDeploymentPausedReasonErrorObject object`

          The deployment's environment was archived.

          - `type: "environment_archived_error"`

        - `BetaManagedAgentsAgentArchivedDeploymentPausedReasonErrorObject object`

          The deployment's agent was archived.

          - `type: "agent_archived_error"`

        - `BetaManagedAgentsEnvironmentNotFoundDeploymentPausedReasonErrorObject object`

          The deployment's environment no longer exists.

          - `type: "environment_not_found_error"`

        - `BetaManagedAgentsVaultNotFoundDeploymentPausedReasonErrorObject object`

          A vault referenced by the deployment no longer exists.

          - `type: "vault_not_found_error"`

        - `BetaManagedAgentsFileNotFoundDeploymentPausedReasonErrorObject object`

          A file resource referenced by the deployment no longer exists.

          - `type: "file_not_found_error"`

        - `BetaManagedAgentsSessionResourceNotFoundDeploymentPausedReasonErrorObject object`

          A referenced resource no longer exists and its kind was not reported.

          - `type: "session_resource_not_found_error"`

        - `BetaManagedAgentsWorkspaceArchivedDeploymentPausedReasonErrorObject object`

          The deployment's workspace was archived.

          - `type: "workspace_archived_error"`

        - `BetaManagedAgentsOrganizationDisabledDeploymentPausedReasonErrorObject object`

          The deployment's organization is disabled.

          - `type: "organization_disabled_error"`

        - `BetaManagedAgentsMemoryStoreArchivedDeploymentPausedReasonErrorObject object`

          A memory store referenced by the deployment is archived.

          - `type: "memory_store_archived_error"`

        - `BetaManagedAgentsSkillNotFoundDeploymentPausedReasonErrorObject object`

          A skill referenced by the deployment's agent no longer exists.

          - `type: "skill_not_found_error"`

        - `BetaManagedAgentsVaultArchivedDeploymentPausedReasonErrorObject object`

          A vault referenced by the deployment is archived.

          - `type: "vault_archived_error"`

        - `BetaManagedAgentsUnknownDeploymentPausedReasonErrorObject object`

          An unrecognized error auto-paused the deployment. A fallback variant; matches a run whose `error.type` is `unknown_error`.

          - `type: "unknown_error"`

        - `BetaManagedAgentsSelfHostedResourcesUnsupportedDeploymentPausedReasonErrorObject object`

          The deployment configures resources, but its environment is self-hosted and cannot mount them.

          - `type: "self_hosted_resources_unsupported_error"`

        - `BetaManagedAgentsMCPEgressBlockedDeploymentPausedReasonErrorObject object`

          An MCP server host used by the deployment's agent is blocked by the environment's network policy.

          - `type: "mcp_egress_blocked_error"`

  - `resources: array of BetaManagedAgentsSessionResourceConfig`

    Resources attached to sessions created from this deployment. Echoes the input minus write-only credentials.

    - `BetaManagedAgentsGitHubRepositoryResourceConfig object`

      A GitHub repository mounted into each session's container. The authorization token is write-only and never returned.

      - `type: "github_repository"`

      - `url: string`

        Github URL of the repository

      - `checkout: optional BetaManagedAgentsBranchCheckout or BetaManagedAgentsCommitCheckout or null`

        Branch or commit to check out. Defaults to the repository's default branch.

        - `BetaManagedAgentsBranchCheckout object`

          - `type: "branch"`

          - `name: string`

            Branch name to check out.

            minLength: 1, maxLength: 255

        - `BetaManagedAgentsCommitCheckout object`

          - `type: "commit"`

          - `sha: string`

            Full commit SHA to check out.

            minLength: 7, maxLength: 64, pattern: ^[0-9a-fA-F]+$

      - `mount_path: optional string or null`

        Mount path in the container. Defaults to `/workspace/<repo-name>`.

    - `BetaManagedAgentsFileResourceConfig object`

      A file mounted into each session's container.

      - `type: "file"`

      - `file_id: string`

        ID of a previously uploaded file.

      - `mount_path: optional string or null`

        Mount path in the container. Defaults to `/mnt/session/uploads/<file_id>`.

    - `BetaManagedAgentsMemoryStoreResourceConfig object`

      A memory store attached to each session created from this deployment.

      - `type: "memory_store"`

      - `memory_store_id: string`

        The memory store ID (memstore_...). Must belong to the caller's organization and workspace.

      - `access: optional "read_write" or "read_only" or null`

        Access mode for the mounted store. Defaults to `read_write`. `read_only` mounts the store as a read-only filesystem.

        - `"read_write"`

        - `"read_only"`

      - `instructions: optional string or null`

        Per-attachment guidance for the agent on how to use this store. Rendered into the memory section of the system prompt. Max 4096 chars.

  - `schedule: BetaManagedAgentsSchedule or null`

    Recurring cron schedule. Presence enables scheduled execution; null means manual-only. Includes computed timestamps (next fire times, last run) on the cron variant.

    - `type: "cron"`

    - `expression: string`

      5-field POSIX cron expression: minute hour day-of-month month day-of-week (e.g., "0 9 * * 1-5" for weekdays at 9am). Day-of-week is 0-7 where 0 and 7 both mean Sunday. Extended cron syntax - seconds or year fields, and the special characters L, W, #, and ? - is not supported, nor are predefined shortcuts (@daily).

      minLength: 1, maxLength: 256

    - `timezone: string`

      IANA timezone identifier (e.g., "America/Los_Angeles", "UTC").

      minLength: 1

    - `last_run_at: optional string or null`

      Time the most recent scheduled run actually started. Null until one completes; preserved after the deployment is archived. Manual runs do not update this.

      format: date-time

    - `upcoming_runs_at: optional array of string`

      Up to 5 timestamps of upcoming cron occurrences. Non-empty for active and paused deployments (reflects what the schedule would do if unpaused); empty once the deployment is archived (`archived_at` set). Each fire is offset by a small per-schedule jitter, so a run will actually start at or shortly after its listed time.

  - `status: BetaManagedAgentsDeploymentStatus`

    Computed status of the deployment: `active` or `paused`. Archived deployments report `active` with `archived_at` set.

    - `"active"`

      The deployment is active and can run sessions. Archived deployments also report this status; check `archived_at` to distinguish them.

    - `"paused"`

      The deployment is paused. Autonomous triggers are suppressed; manual runs are still permitted.

  - `updated_at: string`

    Time the deployment was last updated.

    format: date-time

  - `vault_ids: array of string`

    Vault IDs supplying stored credentials for sessions created from this deployment.

  - `budget: optional BetaManagedAgentsBudgetLimit or null`

    Spend ceiling stamped onto each session created from this deployment. Absent when no budget is set.

    - `type: "limit"`

    - `max_list_cost: BetaMonetaryAmount`

      Maximum list cost the session may accrue. List price is used regardless of any negotiated discount, so the cap fires at or before the actual charge.

      - `amount: string`

        Amount in minor units of the currency, as an integer decimal string with no leading zeros: "2500" is $25.00 and "50" is fifty cents. A string rather than a number so no float rounding is ever applied.

        maxLength: 19, pattern: ^(0|[1-9]\d*)$

      - `currency: BetaCurrency`

        Uppercase ISO-4217 currency code. `USD` is the only currency currently supported; the accepted set is closed and grows only when a new currency is priced.

### Example

```bash
curl https://api.anthropic.com/v1/deployments/$DEPLOYMENT_ID \
    -H 'Content-Type: application/json' \
    -H 'anthropic-version: 2026-10-21' \
    -H 'anthropic-beta: managed-agents-2026-04-01' \
    -H "Authorization: Bearer $ANTHROPIC_API_KEY" \
    -d '{
          "schedule": {
            "expression": "0 9 * * 1-5",
            "timezone": "America/Los_Angeles",
            "type": "cron"
          }
        }'
```

#### Response (200)

```json
{
  "id": "depl_011CZkZcDH3vPqd7xnEfwTai",
  "agent": {
    "id": "agent_011CZkYpogX7uDKUyvBTophP",
    "type": "agent",
    "version": 1
  },
  "archived_at": null,
  "async_tools": {
    "type": "disabled"
  },
  "created_at": "2026-03-15T10:00:00Z",
  "description": "Compiles yesterday's orders into a report every weekday morning.",
  "environment_id": "env_011CZkZ9X2dpNyB7HsEFoRfW",
  "initial_events": [
    {
      "content": [
        {
          "text": "Compile yesterday's orders into report.md.",
          "type": "text"
        }
      ],
      "type": "user.message"
    }
  ],
  "metadata": {},
  "name": "Daily order report",
  "paused_reason": null,
  "resources": [],
  "schedule": {
    "expression": "0 9 * * 1-5",
    "timezone": "America/Los_Angeles",
    "type": "cron",
    "last_run_at": "2026-03-16T16:00:09Z",
    "upcoming_runs_at": [
      "2026-03-17T16:00:00Z",
      "2026-03-18T16:00:00Z"
    ]
  },
  "status": "active",
  "type": "deployment",
  "updated_at": "2026-03-15T10:00:00Z",
  "vault_ids": [
    "vlt_011CZkZDLs7fYzm1hXNPeRjv"
  ],
  "budget": {
    "max_list_cost": {
      "amount": "2500",
      "currency": "USD"
    },
    "type": "limit"
  }
}
```

### Example (Claude Platform on AWS)

```bash
curl https://aws-external-anthropic.$AWS_REGION.api.aws/v1/deployments/$DEPLOYMENT_ID \
    -H 'Content-Type: application/json' \
    -H 'anthropic-version: 2026-10-21' \
    -H 'anthropic-beta: managed-agents-2026-04-01' \
    --aws-sigv4 "aws:amz:$AWS_REGION:aws-external-anthropic" \
    --user "$AWS_ACCESS_KEY_ID:$AWS_SECRET_ACCESS_KEY" \
    -H "x-amz-security-token: $AWS_SESSION_TOKEN" \
    -H "anthropic-workspace-id: $ANTHROPIC_AWS_WORKSPACE_ID" \
    -d '{
          "schedule": {
            "expression": "0 9 * * 1-5",
            "timezone": "America/Los_Angeles",
            "type": "cron"
          }
        }'
```

### Example (Google Cloud, Anthropic managed)

```bash
curl https://claude.googleapis.com/v1/projects/$ANTHROPIC_GOOGLE_CLOUD_PROJECT/locations/global/workspaces/$ANTHROPIC_GOOGLE_CLOUD_WORKSPACE_ID/invoke/v1/deployments/$DEPLOYMENT_ID \
    -H 'Content-Type: application/json' \
    -H 'anthropic-version: 2026-10-21' \
    -H 'anthropic-beta: managed-agents-2026-04-01' \
    -H "Authorization: Bearer $(gcloud auth application-default print-access-token)" \
    -d '{
          "schedule": {
            "expression": "0 9 * * 1-5",
            "timezone": "America/Los_Angeles",
            "type": "cron"
          }
        }'
```

## Archive Deployment

**POST** `/v1/deployments/{deployment_id}/archive`

Archive Deployment

### Path parameters

- `deployment_id: string`

  Unique identifier of the deployment to archive.

### Headers

- `"anthropic-version": optional string`

  The version of the Claude API you want to use.

  Read more about versioning and our version history [here](https://platform.claude.com/docs/en/api/versioning?sdk=http).

- `"anthropic-beta": optional array of AnthropicBeta`

  This endpoint is in beta: requests must send `managed-agents-2026-04-01` in this header.

  - `string`

  - `"computer-use-2024-10-22"`

  - `"computer-use-2025-01-24"`

  - `"output-128k-2025-02-19"`

  - `"mcp-client-2025-04-04"`

  - `"mcp-client-2025-11-20"`

  - `"dev-full-thinking-2025-05-14"`

  - `"interleaved-thinking-2025-05-14"`

  - `"code-execution-2025-05-22"`

  - `"context-1m-2025-08-07"`

  - `"context-management-2025-06-27"`

  - `"model-context-window-exceeded-2025-08-26"`

  - `"fast-mode-2026-02-01"`

  - `"output-300k-2026-03-24"`

  - `"user-profiles-2026-03-24"`

  - `"user-profiles-2026-08-18"`

  - `"user-profiles-2026-09-04"`

  - `"advisor-tool-2026-03-01"`

  - `"managed-agents-2026-04-01"`

  - `"dreaming-2026-04-21"`

  - `"thinking-token-count-2026-05-13"`

  - `"server-side-fallback-2026-06-01"`

  - `"server-side-fallback-2026-07-01"`

  - `"fallback-credit-2026-06-01"`

  - `"fallback-credit-2026-07-01"`

  - `"agent-memory-2026-07-22"`

  - `"mid-conversation-tool-changes-2026-07-01"`

  - `"compact-2026-01-12"`

  - `"computer-use-2025-11-24"`

  - `"mcp-tunnels-2026-06-22"`

  - `"structured-outputs-2025-11-13"`

  - `"task-budgets-2026-03-13"`

  - `"thinking-display-updates-2026-08-18"`

  - `"mid-conversation-output-config-2026-07-01"`

  - `"thinking-binding-controls-2026-08-01"`

  - `"mid-conversation-system-clear-at-2026-08-21"`

  - `"compact-2026-09-04"`

  - `"inline-tools-2026-09-15"`

  - `"mcp-client-2026-09-15"`

  - `"ce-plugins-2026-09-01"`

  - `"spend-limit-reads-2026-09-26"`

  - `"telemetry-destinations-2026-08-11"`

  - `"webhooks-2026-10-07"`

  - `"admin-user-sign-out-2026-10-08"`

  - `"message-threads-2026-08-12"`

  - `"analytics-usage-cost-2026-08-24"`

  - `"experimental-claude-tag-2026-10-21"`

  - `"admin-ip-allowlist-2026-10-22"`

  - `"ce-claude-code-managed-settings-2026-10-06"`

  - `"ce-connectors-2026-09-16"`

  - `"ce-project-tags-2026-10-09"`

  - `"efs-2026-10-01"`

  - `"google-managed-data-controls-2026-09-01"`

  - `"mcp-client-2026-11-21"`

  - `"platform-efs-attestation-2026-11-05"`

  - `"resumption-2026-10-08"`

  - `"thinking-display-titles-2026-12-01"`

  - `"user-profiles-billing-2026-10-01"`

- `"anthropic-workspace-id": optional string`

  Optional header to select the Workspace for this request. The value is a Workspace ID (for example, `wrkspc_011CZkZaBF1tNoB5wlCeusgy`).

  Only needed for credentials that can act on more than one Workspace. A credential that belongs to a specific Workspace may omit it; if sent, it must match that Workspace.

### Returns

- `BetaManagedAgentsDeployment object`

  A deployment is a configured instance of an agent — it binds the agent to everything needed to run it autonomously: an environment, credentials, initial events, and an optional schedule.

  - `type: "deployment"`

  - `id: string`

    Unique identifier for this deployment.

  - `agent: BetaManagedAgentsAgentReference`

    Reference to the agent this deployment runs, resolved to a concrete version.

    - `type: "agent"`

    - `id: string`

    - `version: number`

      format: int32

  - `archived_at: string or null`

    Time the deployment was archived. Null if not archived.

    format: date-time

  - `async_tools: BetaManagedAgentsSessionAsyncTools`

    Whether the agent can keep working and respond to messages while its tool calls run. Applies to each session created from this deployment.

    - `BetaManagedAgentsSessionAsyncToolsEnabled object`

      The agent can keep working while its tool calls run.

      - `type: "enabled"`

    - `BetaManagedAgentsSessionAsyncToolsDisabled object`

      The agent waits for the results of its tool calls before resuming work.

      - `type: "disabled"`

  - `created_at: string`

    Time the deployment was created.

    format: date-time

  - `description: string or null`

    Description of what the deployment does.

  - `environment_id: string`

    ID of the `environment` where sessions run.

  - `initial_events: array of BetaManagedAgentsDeploymentInitialEvent`

    Events sent to each session immediately after creation.

    - `BetaManagedAgentsDeploymentUserMessageEvent object`

      A user message sent to the session.

      - `type: "user.message"`

      - `content: array of BetaManagedAgentsTextBlock or BetaManagedAgentsImageBlock or BetaManagedAgentsDocumentBlock or BetaManagedAgentsRedactedBlock`

        Array of content blocks for the user message.

        - `BetaManagedAgentsTextBlock object`

          Regular text content.

          - `type: "text"`

          - `text: string`

            The text content.

            minLength: 1

        - `BetaManagedAgentsImageBlock object`

          Image content specified directly as base64 data or as a reference via a URL.

          - `type: "image"`

          - `source: BetaManagedAgentsBase64ImageSource or BetaManagedAgentsURLImageSource or BetaManagedAgentsFileImageSource`

            The source of the image data.

            - `BetaManagedAgentsBase64ImageSource object`

              Base64-encoded image data.

              - `type: "base64"`

              - `data: string`

                Base64-encoded image data.

                minLength: 1

              - `media_type: string`

                MIME type of the image (e.g., "image/png", "image/jpeg", "image/gif", "image/webp").

                minLength: 1

            - `BetaManagedAgentsURLImageSource object`

              Image referenced by URL.

              - `type: "url"`

              - `url: string`

                URL of the image to fetch.

                minLength: 1

            - `BetaManagedAgentsFileImageSource object`

              Image referenced by file ID.

              - `type: "file"`

              - `file_id: string`

                ID of a previously uploaded file.

                minLength: 1

        - `BetaManagedAgentsDocumentBlock object`

          Document content, either specified directly as base64 data, as text, or as a reference via a URL.

          - `type: "document"`

          - `source: BetaManagedAgentsBase64DocumentSource or BetaManagedAgentsPlainTextDocumentSource or BetaManagedAgentsURLDocumentSource or BetaManagedAgentsFileDocumentSource`

            The source of the document data.

            - `BetaManagedAgentsBase64DocumentSource object`

              Base64-encoded document data.

              - `type: "base64"`

              - `data: string`

                Base64-encoded document data.

                minLength: 1

              - `media_type: string`

                MIME type of the document (e.g., "application/pdf").

                minLength: 1

            - `BetaManagedAgentsPlainTextDocumentSource object`

              Plain text document content.

              - `type: "text"`

              - `data: string`

                The plain text content.

                minLength: 1

              - `media_type: "text/plain"`

                MIME type of the text content. Must be "text/plain".

            - `BetaManagedAgentsURLDocumentSource object`

              Document referenced by URL.

              - `type: "url"`

              - `url: string`

                URL of the document to fetch.

                minLength: 1

            - `BetaManagedAgentsFileDocumentSource object`

              Document referenced by file ID.

              - `type: "file"`

              - `file_id: string`

                ID of a previously uploaded file.

                minLength: 1

          - `context: optional string or null`

            Additional context about the document for the model.

          - `title: optional string or null`

            The title of the document.

        - `BetaManagedAgentsRedactedBlock object`

          Placeholder for content withheld by Anthropic model policy.

          - `type: "redacted"`

    - `BetaManagedAgentsDeploymentUserDefineOutcomeEvent object`

      An outcome the agent should work toward. The agent begins work on receipt.

      - `type: "user.define_outcome"`

      - `description: string`

        What the agent should produce. This is the task specification.

      - `rubric: BetaManagedAgentsFileRubric or BetaManagedAgentsTextRubric`

        How to grade the outcome. Text or file reference.

        - `BetaManagedAgentsFileRubric object`

          Rubric referenced by a file uploaded via the Files API.

          - `type: "file"`

          - `file_id: string`

            ID of the rubric file.

        - `BetaManagedAgentsTextRubric object`

          Rubric content provided inline as text.

          - `type: "text"`

          - `content: string`

            Rubric content. Plain text or markdown — the grader treats it as freeform text.

      - `max_iterations: optional number or null`

        Eval→revision cycles before giving up. Default 3, max 20.

        format: int32

    - `BetaManagedAgentsDeploymentSystemMessageEvent object`

      Privileged context for the accompanying turn and all subsequent turns, appended to the session's system context as a `role: "system"` turn rather than replacing the top-level system prompt.

      - `type: "system.message"`

      - `content: array of BetaManagedAgentsSystemContentBlock`

        System content blocks to append. Text-only.

        - `type: "text"`

        - `text: string`

          The text content.

          minLength: 1

  - `metadata: map[string]`

    Arbitrary key-value metadata. Maximum 16 pairs.

  - `name: string`

    Human-readable name.

  - `paused_reason: BetaManagedAgentsDeploymentPausedReason or null`

    Why the deployment is `paused`. Non-null exactly when `status` is `paused`; null otherwise.

    - `BetaManagedAgentsManualDeploymentPausedReason object`

      The caller invoked the pause endpoint on the deployment.

      - `type: "manual"`

    - `BetaManagedAgentsErrorDeploymentPausedReason object`

      A scheduled fire recorded a failed run whose error auto-pauses the deployment.

      - `type: "error"`

      - `error: BetaManagedAgentsDeploymentPausedReasonErrorObject`

        The failed run's error.

        - `BetaManagedAgentsEnvironmentArchivedDeploymentPausedReasonErrorObject object`

          The deployment's environment was archived.

          - `type: "environment_archived_error"`

        - `BetaManagedAgentsAgentArchivedDeploymentPausedReasonErrorObject object`

          The deployment's agent was archived.

          - `type: "agent_archived_error"`

        - `BetaManagedAgentsEnvironmentNotFoundDeploymentPausedReasonErrorObject object`

          The deployment's environment no longer exists.

          - `type: "environment_not_found_error"`

        - `BetaManagedAgentsVaultNotFoundDeploymentPausedReasonErrorObject object`

          A vault referenced by the deployment no longer exists.

          - `type: "vault_not_found_error"`

        - `BetaManagedAgentsFileNotFoundDeploymentPausedReasonErrorObject object`

          A file resource referenced by the deployment no longer exists.

          - `type: "file_not_found_error"`

        - `BetaManagedAgentsSessionResourceNotFoundDeploymentPausedReasonErrorObject object`

          A referenced resource no longer exists and its kind was not reported.

          - `type: "session_resource_not_found_error"`

        - `BetaManagedAgentsWorkspaceArchivedDeploymentPausedReasonErrorObject object`

          The deployment's workspace was archived.

          - `type: "workspace_archived_error"`

        - `BetaManagedAgentsOrganizationDisabledDeploymentPausedReasonErrorObject object`

          The deployment's organization is disabled.

          - `type: "organization_disabled_error"`

        - `BetaManagedAgentsMemoryStoreArchivedDeploymentPausedReasonErrorObject object`

          A memory store referenced by the deployment is archived.

          - `type: "memory_store_archived_error"`

        - `BetaManagedAgentsSkillNotFoundDeploymentPausedReasonErrorObject object`

          A skill referenced by the deployment's agent no longer exists.

          - `type: "skill_not_found_error"`

        - `BetaManagedAgentsVaultArchivedDeploymentPausedReasonErrorObject object`

          A vault referenced by the deployment is archived.

          - `type: "vault_archived_error"`

        - `BetaManagedAgentsUnknownDeploymentPausedReasonErrorObject object`

          An unrecognized error auto-paused the deployment. A fallback variant; matches a run whose `error.type` is `unknown_error`.

          - `type: "unknown_error"`

        - `BetaManagedAgentsSelfHostedResourcesUnsupportedDeploymentPausedReasonErrorObject object`

          The deployment configures resources, but its environment is self-hosted and cannot mount them.

          - `type: "self_hosted_resources_unsupported_error"`

        - `BetaManagedAgentsMCPEgressBlockedDeploymentPausedReasonErrorObject object`

          An MCP server host used by the deployment's agent is blocked by the environment's network policy.

          - `type: "mcp_egress_blocked_error"`

  - `resources: array of BetaManagedAgentsSessionResourceConfig`

    Resources attached to sessions created from this deployment. Echoes the input minus write-only credentials.

    - `BetaManagedAgentsGitHubRepositoryResourceConfig object`

      A GitHub repository mounted into each session's container. The authorization token is write-only and never returned.

      - `type: "github_repository"`

      - `url: string`

        Github URL of the repository

      - `checkout: optional BetaManagedAgentsBranchCheckout or BetaManagedAgentsCommitCheckout or null`

        Branch or commit to check out. Defaults to the repository's default branch.

        - `BetaManagedAgentsBranchCheckout object`

          - `type: "branch"`

          - `name: string`

            Branch name to check out.

            minLength: 1, maxLength: 255

        - `BetaManagedAgentsCommitCheckout object`

          - `type: "commit"`

          - `sha: string`

            Full commit SHA to check out.

            minLength: 7, maxLength: 64, pattern: ^[0-9a-fA-F]+$

      - `mount_path: optional string or null`

        Mount path in the container. Defaults to `/workspace/<repo-name>`.

    - `BetaManagedAgentsFileResourceConfig object`

      A file mounted into each session's container.

      - `type: "file"`

      - `file_id: string`

        ID of a previously uploaded file.

      - `mount_path: optional string or null`

        Mount path in the container. Defaults to `/mnt/session/uploads/<file_id>`.

    - `BetaManagedAgentsMemoryStoreResourceConfig object`

      A memory store attached to each session created from this deployment.

      - `type: "memory_store"`

      - `memory_store_id: string`

        The memory store ID (memstore_...). Must belong to the caller's organization and workspace.

      - `access: optional "read_write" or "read_only" or null`

        Access mode for the mounted store. Defaults to `read_write`. `read_only` mounts the store as a read-only filesystem.

        - `"read_write"`

        - `"read_only"`

      - `instructions: optional string or null`

        Per-attachment guidance for the agent on how to use this store. Rendered into the memory section of the system prompt. Max 4096 chars.

  - `schedule: BetaManagedAgentsSchedule or null`

    Recurring cron schedule. Presence enables scheduled execution; null means manual-only. Includes computed timestamps (next fire times, last run) on the cron variant.

    - `type: "cron"`

    - `expression: string`

      5-field POSIX cron expression: minute hour day-of-month month day-of-week (e.g., "0 9 * * 1-5" for weekdays at 9am). Day-of-week is 0-7 where 0 and 7 both mean Sunday. Extended cron syntax - seconds or year fields, and the special characters L, W, #, and ? - is not supported, nor are predefined shortcuts (@daily).

      minLength: 1, maxLength: 256

    - `timezone: string`

      IANA timezone identifier (e.g., "America/Los_Angeles", "UTC").

      minLength: 1

    - `last_run_at: optional string or null`

      Time the most recent scheduled run actually started. Null until one completes; preserved after the deployment is archived. Manual runs do not update this.

      format: date-time

    - `upcoming_runs_at: optional array of string`

      Up to 5 timestamps of upcoming cron occurrences. Non-empty for active and paused deployments (reflects what the schedule would do if unpaused); empty once the deployment is archived (`archived_at` set). Each fire is offset by a small per-schedule jitter, so a run will actually start at or shortly after its listed time.

  - `status: BetaManagedAgentsDeploymentStatus`

    Computed status of the deployment: `active` or `paused`. Archived deployments report `active` with `archived_at` set.

    - `"active"`

      The deployment is active and can run sessions. Archived deployments also report this status; check `archived_at` to distinguish them.

    - `"paused"`

      The deployment is paused. Autonomous triggers are suppressed; manual runs are still permitted.

  - `updated_at: string`

    Time the deployment was last updated.

    format: date-time

  - `vault_ids: array of string`

    Vault IDs supplying stored credentials for sessions created from this deployment.

  - `budget: optional BetaManagedAgentsBudgetLimit or null`

    Spend ceiling stamped onto each session created from this deployment. Absent when no budget is set.

    - `type: "limit"`

    - `max_list_cost: BetaMonetaryAmount`

      Maximum list cost the session may accrue. List price is used regardless of any negotiated discount, so the cap fires at or before the actual charge.

      - `amount: string`

        Amount in minor units of the currency, as an integer decimal string with no leading zeros: "2500" is $25.00 and "50" is fifty cents. A string rather than a number so no float rounding is ever applied.

        maxLength: 19, pattern: ^(0|[1-9]\d*)$

      - `currency: BetaCurrency`

        Uppercase ISO-4217 currency code. `USD` is the only currency currently supported; the accepted set is closed and grows only when a new currency is priced.

### Example

```bash
curl https://api.anthropic.com/v1/deployments/$DEPLOYMENT_ID/archive \
    -X POST \
    -H 'Content-Length: 0' \
    -H 'anthropic-version: 2026-10-21' \
    -H 'anthropic-beta: managed-agents-2026-04-01' \
    -H "Authorization: Bearer $ANTHROPIC_API_KEY"
```

#### Response (200)

```json
{
  "id": "depl_011CZkZcDH3vPqd7xnEfwTai",
  "agent": {
    "id": "agent_011CZkYpogX7uDKUyvBTophP",
    "type": "agent",
    "version": 1
  },
  "archived_at": null,
  "async_tools": {
    "type": "disabled"
  },
  "created_at": "2026-03-15T10:00:00Z",
  "description": "Compiles yesterday's orders into a report every weekday morning.",
  "environment_id": "env_011CZkZ9X2dpNyB7HsEFoRfW",
  "initial_events": [
    {
      "content": [
        {
          "text": "Compile yesterday's orders into report.md.",
          "type": "text"
        }
      ],
      "type": "user.message"
    }
  ],
  "metadata": {},
  "name": "Daily order report",
  "paused_reason": null,
  "resources": [],
  "schedule": {
    "expression": "0 9 * * 1-5",
    "timezone": "America/Los_Angeles",
    "type": "cron",
    "last_run_at": "2026-03-16T16:00:09Z",
    "upcoming_runs_at": [
      "2026-03-17T16:00:00Z",
      "2026-03-18T16:00:00Z"
    ]
  },
  "status": "active",
  "type": "deployment",
  "updated_at": "2026-03-15T10:00:00Z",
  "vault_ids": [
    "vlt_011CZkZDLs7fYzm1hXNPeRjv"
  ],
  "budget": {
    "max_list_cost": {
      "amount": "2500",
      "currency": "USD"
    },
    "type": "limit"
  }
}
```

### Example (Claude Platform on AWS)

```bash
curl https://aws-external-anthropic.$AWS_REGION.api.aws/v1/deployments/$DEPLOYMENT_ID/archive \
    -X POST \
    -H 'anthropic-version: 2026-10-21' \
    -H 'anthropic-beta: managed-agents-2026-04-01' \
    --aws-sigv4 "aws:amz:$AWS_REGION:aws-external-anthropic" \
    --user "$AWS_ACCESS_KEY_ID:$AWS_SECRET_ACCESS_KEY" \
    -H "x-amz-security-token: $AWS_SESSION_TOKEN" \
    -H "anthropic-workspace-id: $ANTHROPIC_AWS_WORKSPACE_ID"
```

### Example (Google Cloud, Anthropic managed)

```bash
curl https://claude.googleapis.com/v1/projects/$ANTHROPIC_GOOGLE_CLOUD_PROJECT/locations/global/workspaces/$ANTHROPIC_GOOGLE_CLOUD_WORKSPACE_ID/invoke/v1/deployments/$DEPLOYMENT_ID/archive \
    -X POST \
    -H 'Content-Length: 0' \
    -H 'anthropic-version: 2026-10-21' \
    -H 'anthropic-beta: managed-agents-2026-04-01' \
    -H "Authorization: Bearer $(gcloud auth application-default print-access-token)"
```

## Run Deployment Now

**POST** `/v1/deployments/{deployment_id}/run`

Run Deployment Now

### Path parameters

- `deployment_id: string`

  Unique identifier of the deployment to run.

### Headers

- `"anthropic-version": optional string`

  The version of the Claude API you want to use.

  Read more about versioning and our version history [here](https://platform.claude.com/docs/en/api/versioning?sdk=http).

- `"anthropic-beta": optional array of AnthropicBeta`

  This endpoint is in beta: requests must send `managed-agents-2026-04-01` in this header.

  - `string`

  - `"computer-use-2024-10-22"`

  - `"computer-use-2025-01-24"`

  - `"output-128k-2025-02-19"`

  - `"mcp-client-2025-04-04"`

  - `"mcp-client-2025-11-20"`

  - `"dev-full-thinking-2025-05-14"`

  - `"interleaved-thinking-2025-05-14"`

  - `"code-execution-2025-05-22"`

  - `"context-1m-2025-08-07"`

  - `"context-management-2025-06-27"`

  - `"model-context-window-exceeded-2025-08-26"`

  - `"fast-mode-2026-02-01"`

  - `"output-300k-2026-03-24"`

  - `"user-profiles-2026-03-24"`

  - `"user-profiles-2026-08-18"`

  - `"user-profiles-2026-09-04"`

  - `"advisor-tool-2026-03-01"`

  - `"managed-agents-2026-04-01"`

  - `"dreaming-2026-04-21"`

  - `"thinking-token-count-2026-05-13"`

  - `"server-side-fallback-2026-06-01"`

  - `"server-side-fallback-2026-07-01"`

  - `"fallback-credit-2026-06-01"`

  - `"fallback-credit-2026-07-01"`

  - `"agent-memory-2026-07-22"`

  - `"mid-conversation-tool-changes-2026-07-01"`

  - `"compact-2026-01-12"`

  - `"computer-use-2025-11-24"`

  - `"mcp-tunnels-2026-06-22"`

  - `"structured-outputs-2025-11-13"`

  - `"task-budgets-2026-03-13"`

  - `"thinking-display-updates-2026-08-18"`

  - `"mid-conversation-output-config-2026-07-01"`

  - `"thinking-binding-controls-2026-08-01"`

  - `"mid-conversation-system-clear-at-2026-08-21"`

  - `"compact-2026-09-04"`

  - `"inline-tools-2026-09-15"`

  - `"mcp-client-2026-09-15"`

  - `"ce-plugins-2026-09-01"`

  - `"spend-limit-reads-2026-09-26"`

  - `"telemetry-destinations-2026-08-11"`

  - `"webhooks-2026-10-07"`

  - `"admin-user-sign-out-2026-10-08"`

  - `"message-threads-2026-08-12"`

  - `"analytics-usage-cost-2026-08-24"`

  - `"experimental-claude-tag-2026-10-21"`

  - `"admin-ip-allowlist-2026-10-22"`

  - `"ce-claude-code-managed-settings-2026-10-06"`

  - `"ce-connectors-2026-09-16"`

  - `"ce-project-tags-2026-10-09"`

  - `"efs-2026-10-01"`

  - `"google-managed-data-controls-2026-09-01"`

  - `"mcp-client-2026-11-21"`

  - `"platform-efs-attestation-2026-11-05"`

  - `"resumption-2026-10-08"`

  - `"thinking-display-titles-2026-12-01"`

  - `"user-profiles-billing-2026-10-01"`

- `"anthropic-workspace-id": optional string`

  Optional header to select the Workspace for this request. The value is a Workspace ID (for example, `wrkspc_011CZkZaBF1tNoB5wlCeusgy`).

  Only needed for credentials that can act on more than one Workspace. A credential that belongs to a specific Workspace may omit it; if sent, it must match that Workspace.

### Returns

- `BetaManagedAgentsDeploymentRun object`

  A persistent, append-only record of a single deployment execution. Records session creation success or failure — no session lifecycle tracking.

  - `type: "deployment_run"`

  - `id: string`

    Unique identifier for this run (`drun_...`).

  - `agent: BetaManagedAgentsAgentReference`

    Snapshot of the agent at fire time. Always fully resolved — deployments pin agent + version.

    - `type: "agent"`

    - `id: string`

    - `version: number`

      format: int32

  - `created_at: string`

    Time this run record was persisted.

    format: date-time

  - `deployment_id: string`

    ID of the deployment that produced this run.

  - `error: BetaManagedAgentsEnvironmentArchivedRunErrorObject or BetaManagedAgentsAgentArchivedRunErrorObject or BetaManagedAgentsEnvironmentNotFoundRunErrorObject or 13 more or null`

    Populated on creation failure. Null on success. Exactly one of `session_id` or `error` is non-null.

    - `BetaManagedAgentsEnvironmentArchivedRunErrorObject object`

      The deployment's environment was archived.

      - `type: "environment_archived_error"`

      - `message: string`

        Human-readable error description.

    - `BetaManagedAgentsAgentArchivedRunErrorObject object`

      The deployment's agent was archived.

      - `type: "agent_archived_error"`

      - `message: string`

        Human-readable error description.

    - `BetaManagedAgentsEnvironmentNotFoundRunErrorObject object`

      The deployment's environment no longer exists.

      - `type: "environment_not_found_error"`

      - `message: string`

        Human-readable error description.

    - `BetaManagedAgentsVaultNotFoundRunErrorObject object`

      A vault referenced by the deployment no longer exists.

      - `type: "vault_not_found_error"`

      - `message: string`

        Human-readable error description.

    - `BetaManagedAgentsVaultArchivedRunErrorObject object`

      A vault referenced by the deployment is archived.

      - `type: "vault_archived_error"`

      - `message: string`

        Human-readable error description.

    - `BetaManagedAgentsFileNotFoundRunErrorObject object`

      A file resource referenced by the deployment no longer exists.

      - `type: "file_not_found_error"`

      - `message: string`

        Human-readable error description.

    - `BetaManagedAgentsMemoryStoreArchivedRunErrorObject object`

      A memory store referenced by the deployment is archived.

      - `type: "memory_store_archived_error"`

      - `message: string`

        Human-readable error description.

    - `BetaManagedAgentsSkillNotFoundRunErrorObject object`

      A skill referenced by the deployment's agent no longer exists.

      - `type: "skill_not_found_error"`

      - `message: string`

        Human-readable error description.

    - `BetaManagedAgentsSessionResourceNotFoundRunErrorObject object`

      A referenced resource no longer exists and its kind was not reported.

      - `type: "session_resource_not_found_error"`

      - `message: string`

        Human-readable error description.

    - `BetaManagedAgentsWorkspaceArchivedRunErrorObject object`

      The deployment's workspace was archived.

      - `type: "workspace_archived_error"`

      - `message: string`

        Human-readable error description.

    - `BetaManagedAgentsOrganizationDisabledRunErrorObject object`

      The deployment's organization is disabled.

      - `type: "organization_disabled_error"`

      - `message: string`

        Human-readable error description.

    - `BetaManagedAgentsSessionRateLimitedRunErrorObject object`

      Session creation was rejected due to rate limiting. The schedule keeps firing; subsequent runs may succeed.

      - `type: "session_rate_limited_error"`

      - `message: string`

        Human-readable error description.

    - `BetaManagedAgentsSessionCreationRejectedRunErrorObject object`

      The session create request was rejected with a non-retryable validation error.

      - `type: "session_creation_rejected_error"`

      - `message: string`

        Human-readable error description.

    - `BetaManagedAgentsUnknownRunErrorObject object`

      An unknown or unexpected error caused the run to fail. A fallback variant; clients that do not recognize a new error type can match on message alone.

      - `type: "unknown_error"`

      - `message: string`

        Human-readable error description.

    - `BetaManagedAgentsSelfHostedResourcesUnsupportedRunErrorObject object`

      The deployment configures resources, but its environment is self-hosted and cannot mount them.

      - `type: "self_hosted_resources_unsupported_error"`

      - `message: string`

        Human-readable error description.

    - `BetaManagedAgentsMCPEgressBlockedRunErrorObject object`

      An MCP server host used by the deployment's agent is blocked by the environment's network policy.

      - `type: "mcp_egress_blocked_error"`

      - `message: string`

        Human-readable error description.

  - `session_id: string or null`

    Populated on success. Null on creation failure. Exactly one of `session_id` or `error` is non-null.

  - `trigger_context: BetaManagedAgentsTriggerContext`

    What triggered this run and trigger-specific metadata.

    - `BetaManagedAgentsScheduleTriggerContext object`

      The run was fired by the deployment's cron schedule.

      - `type: "schedule"`

      - `scheduled_at: string`

        The UTC instant at which the cron expression matched in the configured timezone, before jitter is applied. At most one run is recorded per (`deployment_id`, `scheduled_at`) pair.

        format: date-time

    - `BetaManagedAgentsManualTriggerContext object`

      The run was started manually by creating a session directly against the deployment.

      - `type: "manual"`

### Example

```bash
curl https://api.anthropic.com/v1/deployments/$DEPLOYMENT_ID/run \
    -X POST \
    -H 'Content-Length: 0' \
    -H 'anthropic-version: 2026-10-21' \
    -H 'anthropic-beta: managed-agents-2026-04-01' \
    -H "Authorization: Bearer $ANTHROPIC_API_KEY"
```

#### Response (200)

```json
{
  "id": "id",
  "agent": {
    "id": "agent_011CZkYqphY8vELVzwCUpqiQ",
    "type": "agent",
    "version": 1
  },
  "created_at": "2019-12-27T18:11:19.117Z",
  "deployment_id": "deployment_id",
  "error": {
    "message": "message",
    "type": "environment_archived_error"
  },
  "session_id": "session_id",
  "trigger_context": {
    "scheduled_at": "2019-12-27T18:11:19.117Z",
    "type": "schedule"
  },
  "type": "deployment_run"
}
```

### Example (Claude Platform on AWS)

```bash
curl https://aws-external-anthropic.$AWS_REGION.api.aws/v1/deployments/$DEPLOYMENT_ID/run \
    -X POST \
    -H 'anthropic-version: 2026-10-21' \
    -H 'anthropic-beta: managed-agents-2026-04-01' \
    --aws-sigv4 "aws:amz:$AWS_REGION:aws-external-anthropic" \
    --user "$AWS_ACCESS_KEY_ID:$AWS_SECRET_ACCESS_KEY" \
    -H "x-amz-security-token: $AWS_SESSION_TOKEN" \
    -H "anthropic-workspace-id: $ANTHROPIC_AWS_WORKSPACE_ID"
```

### Example (Google Cloud, Anthropic managed)

```bash
curl https://claude.googleapis.com/v1/projects/$ANTHROPIC_GOOGLE_CLOUD_PROJECT/locations/global/workspaces/$ANTHROPIC_GOOGLE_CLOUD_WORKSPACE_ID/invoke/v1/deployments/$DEPLOYMENT_ID/run \
    -X POST \
    -H 'Content-Length: 0' \
    -H 'anthropic-version: 2026-10-21' \
    -H 'anthropic-beta: managed-agents-2026-04-01' \
    -H "Authorization: Bearer $(gcloud auth application-default print-access-token)"
```

## Pause Deployment

**POST** `/v1/deployments/{deployment_id}/pause`

Pause Deployment

### Path parameters

- `deployment_id: string`

  Unique identifier of the deployment to pause.

### Headers

- `"anthropic-version": optional string`

  The version of the Claude API you want to use.

  Read more about versioning and our version history [here](https://platform.claude.com/docs/en/api/versioning?sdk=http).

- `"anthropic-beta": optional array of AnthropicBeta`

  This endpoint is in beta: requests must send `managed-agents-2026-04-01` in this header.

  - `string`

  - `"computer-use-2024-10-22"`

  - `"computer-use-2025-01-24"`

  - `"output-128k-2025-02-19"`

  - `"mcp-client-2025-04-04"`

  - `"mcp-client-2025-11-20"`

  - `"dev-full-thinking-2025-05-14"`

  - `"interleaved-thinking-2025-05-14"`

  - `"code-execution-2025-05-22"`

  - `"context-1m-2025-08-07"`

  - `"context-management-2025-06-27"`

  - `"model-context-window-exceeded-2025-08-26"`

  - `"fast-mode-2026-02-01"`

  - `"output-300k-2026-03-24"`

  - `"user-profiles-2026-03-24"`

  - `"user-profiles-2026-08-18"`

  - `"user-profiles-2026-09-04"`

  - `"advisor-tool-2026-03-01"`

  - `"managed-agents-2026-04-01"`

  - `"dreaming-2026-04-21"`

  - `"thinking-token-count-2026-05-13"`

  - `"server-side-fallback-2026-06-01"`

  - `"server-side-fallback-2026-07-01"`

  - `"fallback-credit-2026-06-01"`

  - `"fallback-credit-2026-07-01"`

  - `"agent-memory-2026-07-22"`

  - `"mid-conversation-tool-changes-2026-07-01"`

  - `"compact-2026-01-12"`

  - `"computer-use-2025-11-24"`

  - `"mcp-tunnels-2026-06-22"`

  - `"structured-outputs-2025-11-13"`

  - `"task-budgets-2026-03-13"`

  - `"thinking-display-updates-2026-08-18"`

  - `"mid-conversation-output-config-2026-07-01"`

  - `"thinking-binding-controls-2026-08-01"`

  - `"mid-conversation-system-clear-at-2026-08-21"`

  - `"compact-2026-09-04"`

  - `"inline-tools-2026-09-15"`

  - `"mcp-client-2026-09-15"`

  - `"ce-plugins-2026-09-01"`

  - `"spend-limit-reads-2026-09-26"`

  - `"telemetry-destinations-2026-08-11"`

  - `"webhooks-2026-10-07"`

  - `"admin-user-sign-out-2026-10-08"`

  - `"message-threads-2026-08-12"`

  - `"analytics-usage-cost-2026-08-24"`

  - `"experimental-claude-tag-2026-10-21"`

  - `"admin-ip-allowlist-2026-10-22"`

  - `"ce-claude-code-managed-settings-2026-10-06"`

  - `"ce-connectors-2026-09-16"`

  - `"ce-project-tags-2026-10-09"`

  - `"efs-2026-10-01"`

  - `"google-managed-data-controls-2026-09-01"`

  - `"mcp-client-2026-11-21"`

  - `"platform-efs-attestation-2026-11-05"`

  - `"resumption-2026-10-08"`

  - `"thinking-display-titles-2026-12-01"`

  - `"user-profiles-billing-2026-10-01"`

- `"anthropic-workspace-id": optional string`

  Optional header to select the Workspace for this request. The value is a Workspace ID (for example, `wrkspc_011CZkZaBF1tNoB5wlCeusgy`).

  Only needed for credentials that can act on more than one Workspace. A credential that belongs to a specific Workspace may omit it; if sent, it must match that Workspace.

### Returns

- `BetaManagedAgentsDeployment object`

  A deployment is a configured instance of an agent — it binds the agent to everything needed to run it autonomously: an environment, credentials, initial events, and an optional schedule.

  - `type: "deployment"`

  - `id: string`

    Unique identifier for this deployment.

  - `agent: BetaManagedAgentsAgentReference`

    Reference to the agent this deployment runs, resolved to a concrete version.

    - `type: "agent"`

    - `id: string`

    - `version: number`

      format: int32

  - `archived_at: string or null`

    Time the deployment was archived. Null if not archived.

    format: date-time

  - `async_tools: BetaManagedAgentsSessionAsyncTools`

    Whether the agent can keep working and respond to messages while its tool calls run. Applies to each session created from this deployment.

    - `BetaManagedAgentsSessionAsyncToolsEnabled object`

      The agent can keep working while its tool calls run.

      - `type: "enabled"`

    - `BetaManagedAgentsSessionAsyncToolsDisabled object`

      The agent waits for the results of its tool calls before resuming work.

      - `type: "disabled"`

  - `created_at: string`

    Time the deployment was created.

    format: date-time

  - `description: string or null`

    Description of what the deployment does.

  - `environment_id: string`

    ID of the `environment` where sessions run.

  - `initial_events: array of BetaManagedAgentsDeploymentInitialEvent`

    Events sent to each session immediately after creation.

    - `BetaManagedAgentsDeploymentUserMessageEvent object`

      A user message sent to the session.

      - `type: "user.message"`

      - `content: array of BetaManagedAgentsTextBlock or BetaManagedAgentsImageBlock or BetaManagedAgentsDocumentBlock or BetaManagedAgentsRedactedBlock`

        Array of content blocks for the user message.

        - `BetaManagedAgentsTextBlock object`

          Regular text content.

          - `type: "text"`

          - `text: string`

            The text content.

            minLength: 1

        - `BetaManagedAgentsImageBlock object`

          Image content specified directly as base64 data or as a reference via a URL.

          - `type: "image"`

          - `source: BetaManagedAgentsBase64ImageSource or BetaManagedAgentsURLImageSource or BetaManagedAgentsFileImageSource`

            The source of the image data.

            - `BetaManagedAgentsBase64ImageSource object`

              Base64-encoded image data.

              - `type: "base64"`

              - `data: string`

                Base64-encoded image data.

                minLength: 1

              - `media_type: string`

                MIME type of the image (e.g., "image/png", "image/jpeg", "image/gif", "image/webp").

                minLength: 1

            - `BetaManagedAgentsURLImageSource object`

              Image referenced by URL.

              - `type: "url"`

              - `url: string`

                URL of the image to fetch.

                minLength: 1

            - `BetaManagedAgentsFileImageSource object`

              Image referenced by file ID.

              - `type: "file"`

              - `file_id: string`

                ID of a previously uploaded file.

                minLength: 1

        - `BetaManagedAgentsDocumentBlock object`

          Document content, either specified directly as base64 data, as text, or as a reference via a URL.

          - `type: "document"`

          - `source: BetaManagedAgentsBase64DocumentSource or BetaManagedAgentsPlainTextDocumentSource or BetaManagedAgentsURLDocumentSource or BetaManagedAgentsFileDocumentSource`

            The source of the document data.

            - `BetaManagedAgentsBase64DocumentSource object`

              Base64-encoded document data.

              - `type: "base64"`

              - `data: string`

                Base64-encoded document data.

                minLength: 1

              - `media_type: string`

                MIME type of the document (e.g., "application/pdf").

                minLength: 1

            - `BetaManagedAgentsPlainTextDocumentSource object`

              Plain text document content.

              - `type: "text"`

              - `data: string`

                The plain text content.

                minLength: 1

              - `media_type: "text/plain"`

                MIME type of the text content. Must be "text/plain".

            - `BetaManagedAgentsURLDocumentSource object`

              Document referenced by URL.

              - `type: "url"`

              - `url: string`

                URL of the document to fetch.

                minLength: 1

            - `BetaManagedAgentsFileDocumentSource object`

              Document referenced by file ID.

              - `type: "file"`

              - `file_id: string`

                ID of a previously uploaded file.

                minLength: 1

          - `context: optional string or null`

            Additional context about the document for the model.

          - `title: optional string or null`

            The title of the document.

        - `BetaManagedAgentsRedactedBlock object`

          Placeholder for content withheld by Anthropic model policy.

          - `type: "redacted"`

    - `BetaManagedAgentsDeploymentUserDefineOutcomeEvent object`

      An outcome the agent should work toward. The agent begins work on receipt.

      - `type: "user.define_outcome"`

      - `description: string`

        What the agent should produce. This is the task specification.

      - `rubric: BetaManagedAgentsFileRubric or BetaManagedAgentsTextRubric`

        How to grade the outcome. Text or file reference.

        - `BetaManagedAgentsFileRubric object`

          Rubric referenced by a file uploaded via the Files API.

          - `type: "file"`

          - `file_id: string`

            ID of the rubric file.

        - `BetaManagedAgentsTextRubric object`

          Rubric content provided inline as text.

          - `type: "text"`

          - `content: string`

            Rubric content. Plain text or markdown — the grader treats it as freeform text.

      - `max_iterations: optional number or null`

        Eval→revision cycles before giving up. Default 3, max 20.

        format: int32

    - `BetaManagedAgentsDeploymentSystemMessageEvent object`

      Privileged context for the accompanying turn and all subsequent turns, appended to the session's system context as a `role: "system"` turn rather than replacing the top-level system prompt.

      - `type: "system.message"`

      - `content: array of BetaManagedAgentsSystemContentBlock`

        System content blocks to append. Text-only.

        - `type: "text"`

        - `text: string`

          The text content.

          minLength: 1

  - `metadata: map[string]`

    Arbitrary key-value metadata. Maximum 16 pairs.

  - `name: string`

    Human-readable name.

  - `paused_reason: BetaManagedAgentsDeploymentPausedReason or null`

    Why the deployment is `paused`. Non-null exactly when `status` is `paused`; null otherwise.

    - `BetaManagedAgentsManualDeploymentPausedReason object`

      The caller invoked the pause endpoint on the deployment.

      - `type: "manual"`

    - `BetaManagedAgentsErrorDeploymentPausedReason object`

      A scheduled fire recorded a failed run whose error auto-pauses the deployment.

      - `type: "error"`

      - `error: BetaManagedAgentsDeploymentPausedReasonErrorObject`

        The failed run's error.

        - `BetaManagedAgentsEnvironmentArchivedDeploymentPausedReasonErrorObject object`

          The deployment's environment was archived.

          - `type: "environment_archived_error"`

        - `BetaManagedAgentsAgentArchivedDeploymentPausedReasonErrorObject object`

          The deployment's agent was archived.

          - `type: "agent_archived_error"`

        - `BetaManagedAgentsEnvironmentNotFoundDeploymentPausedReasonErrorObject object`

          The deployment's environment no longer exists.

          - `type: "environment_not_found_error"`

        - `BetaManagedAgentsVaultNotFoundDeploymentPausedReasonErrorObject object`

          A vault referenced by the deployment no longer exists.

          - `type: "vault_not_found_error"`

        - `BetaManagedAgentsFileNotFoundDeploymentPausedReasonErrorObject object`

          A file resource referenced by the deployment no longer exists.

          - `type: "file_not_found_error"`

        - `BetaManagedAgentsSessionResourceNotFoundDeploymentPausedReasonErrorObject object`

          A referenced resource no longer exists and its kind was not reported.

          - `type: "session_resource_not_found_error"`

        - `BetaManagedAgentsWorkspaceArchivedDeploymentPausedReasonErrorObject object`

          The deployment's workspace was archived.

          - `type: "workspace_archived_error"`

        - `BetaManagedAgentsOrganizationDisabledDeploymentPausedReasonErrorObject object`

          The deployment's organization is disabled.

          - `type: "organization_disabled_error"`

        - `BetaManagedAgentsMemoryStoreArchivedDeploymentPausedReasonErrorObject object`

          A memory store referenced by the deployment is archived.

          - `type: "memory_store_archived_error"`

        - `BetaManagedAgentsSkillNotFoundDeploymentPausedReasonErrorObject object`

          A skill referenced by the deployment's agent no longer exists.

          - `type: "skill_not_found_error"`

        - `BetaManagedAgentsVaultArchivedDeploymentPausedReasonErrorObject object`

          A vault referenced by the deployment is archived.

          - `type: "vault_archived_error"`

        - `BetaManagedAgentsUnknownDeploymentPausedReasonErrorObject object`

          An unrecognized error auto-paused the deployment. A fallback variant; matches a run whose `error.type` is `unknown_error`.

          - `type: "unknown_error"`

        - `BetaManagedAgentsSelfHostedResourcesUnsupportedDeploymentPausedReasonErrorObject object`

          The deployment configures resources, but its environment is self-hosted and cannot mount them.

          - `type: "self_hosted_resources_unsupported_error"`

        - `BetaManagedAgentsMCPEgressBlockedDeploymentPausedReasonErrorObject object`

          An MCP server host used by the deployment's agent is blocked by the environment's network policy.

          - `type: "mcp_egress_blocked_error"`

  - `resources: array of BetaManagedAgentsSessionResourceConfig`

    Resources attached to sessions created from this deployment. Echoes the input minus write-only credentials.

    - `BetaManagedAgentsGitHubRepositoryResourceConfig object`

      A GitHub repository mounted into each session's container. The authorization token is write-only and never returned.

      - `type: "github_repository"`

      - `url: string`

        Github URL of the repository

      - `checkout: optional BetaManagedAgentsBranchCheckout or BetaManagedAgentsCommitCheckout or null`

        Branch or commit to check out. Defaults to the repository's default branch.

        - `BetaManagedAgentsBranchCheckout object`

          - `type: "branch"`

          - `name: string`

            Branch name to check out.

            minLength: 1, maxLength: 255

        - `BetaManagedAgentsCommitCheckout object`

          - `type: "commit"`

          - `sha: string`

            Full commit SHA to check out.

            minLength: 7, maxLength: 64, pattern: ^[0-9a-fA-F]+$

      - `mount_path: optional string or null`

        Mount path in the container. Defaults to `/workspace/<repo-name>`.

    - `BetaManagedAgentsFileResourceConfig object`

      A file mounted into each session's container.

      - `type: "file"`

      - `file_id: string`

        ID of a previously uploaded file.

      - `mount_path: optional string or null`

        Mount path in the container. Defaults to `/mnt/session/uploads/<file_id>`.

    - `BetaManagedAgentsMemoryStoreResourceConfig object`

      A memory store attached to each session created from this deployment.

      - `type: "memory_store"`

      - `memory_store_id: string`

        The memory store ID (memstore_...). Must belong to the caller's organization and workspace.

      - `access: optional "read_write" or "read_only" or null`

        Access mode for the mounted store. Defaults to `read_write`. `read_only` mounts the store as a read-only filesystem.

        - `"read_write"`

        - `"read_only"`

      - `instructions: optional string or null`

        Per-attachment guidance for the agent on how to use this store. Rendered into the memory section of the system prompt. Max 4096 chars.

  - `schedule: BetaManagedAgentsSchedule or null`

    Recurring cron schedule. Presence enables scheduled execution; null means manual-only. Includes computed timestamps (next fire times, last run) on the cron variant.

    - `type: "cron"`

    - `expression: string`

      5-field POSIX cron expression: minute hour day-of-month month day-of-week (e.g., "0 9 * * 1-5" for weekdays at 9am). Day-of-week is 0-7 where 0 and 7 both mean Sunday. Extended cron syntax - seconds or year fields, and the special characters L, W, #, and ? - is not supported, nor are predefined shortcuts (@daily).

      minLength: 1, maxLength: 256

    - `timezone: string`

      IANA timezone identifier (e.g., "America/Los_Angeles", "UTC").

      minLength: 1

    - `last_run_at: optional string or null`

      Time the most recent scheduled run actually started. Null until one completes; preserved after the deployment is archived. Manual runs do not update this.

      format: date-time

    - `upcoming_runs_at: optional array of string`

      Up to 5 timestamps of upcoming cron occurrences. Non-empty for active and paused deployments (reflects what the schedule would do if unpaused); empty once the deployment is archived (`archived_at` set). Each fire is offset by a small per-schedule jitter, so a run will actually start at or shortly after its listed time.

  - `status: BetaManagedAgentsDeploymentStatus`

    Computed status of the deployment: `active` or `paused`. Archived deployments report `active` with `archived_at` set.

    - `"active"`

      The deployment is active and can run sessions. Archived deployments also report this status; check `archived_at` to distinguish them.

    - `"paused"`

      The deployment is paused. Autonomous triggers are suppressed; manual runs are still permitted.

  - `updated_at: string`

    Time the deployment was last updated.

    format: date-time

  - `vault_ids: array of string`

    Vault IDs supplying stored credentials for sessions created from this deployment.

  - `budget: optional BetaManagedAgentsBudgetLimit or null`

    Spend ceiling stamped onto each session created from this deployment. Absent when no budget is set.

    - `type: "limit"`

    - `max_list_cost: BetaMonetaryAmount`

      Maximum list cost the session may accrue. List price is used regardless of any negotiated discount, so the cap fires at or before the actual charge.

      - `amount: string`

        Amount in minor units of the currency, as an integer decimal string with no leading zeros: "2500" is $25.00 and "50" is fifty cents. A string rather than a number so no float rounding is ever applied.

        maxLength: 19, pattern: ^(0|[1-9]\d*)$

      - `currency: BetaCurrency`

        Uppercase ISO-4217 currency code. `USD` is the only currency currently supported; the accepted set is closed and grows only when a new currency is priced.

### Example

```bash
curl https://api.anthropic.com/v1/deployments/$DEPLOYMENT_ID/pause \
    -X POST \
    -H 'Content-Length: 0' \
    -H 'anthropic-version: 2026-10-21' \
    -H 'anthropic-beta: managed-agents-2026-04-01' \
    -H "Authorization: Bearer $ANTHROPIC_API_KEY"
```

#### Response (200)

```json
{
  "id": "depl_011CZkZcDH3vPqd7xnEfwTai",
  "agent": {
    "id": "agent_011CZkYpogX7uDKUyvBTophP",
    "type": "agent",
    "version": 1
  },
  "archived_at": null,
  "async_tools": {
    "type": "disabled"
  },
  "created_at": "2026-03-15T10:00:00Z",
  "description": "Compiles yesterday's orders into a report every weekday morning.",
  "environment_id": "env_011CZkZ9X2dpNyB7HsEFoRfW",
  "initial_events": [
    {
      "content": [
        {
          "text": "Compile yesterday's orders into report.md.",
          "type": "text"
        }
      ],
      "type": "user.message"
    }
  ],
  "metadata": {},
  "name": "Daily order report",
  "paused_reason": null,
  "resources": [],
  "schedule": {
    "expression": "0 9 * * 1-5",
    "timezone": "America/Los_Angeles",
    "type": "cron",
    "last_run_at": "2026-03-16T16:00:09Z",
    "upcoming_runs_at": [
      "2026-03-17T16:00:00Z",
      "2026-03-18T16:00:00Z"
    ]
  },
  "status": "active",
  "type": "deployment",
  "updated_at": "2026-03-15T10:00:00Z",
  "vault_ids": [
    "vlt_011CZkZDLs7fYzm1hXNPeRjv"
  ],
  "budget": {
    "max_list_cost": {
      "amount": "2500",
      "currency": "USD"
    },
    "type": "limit"
  }
}
```

### Example (Claude Platform on AWS)

```bash
curl https://aws-external-anthropic.$AWS_REGION.api.aws/v1/deployments/$DEPLOYMENT_ID/pause \
    -X POST \
    -H 'anthropic-version: 2026-10-21' \
    -H 'anthropic-beta: managed-agents-2026-04-01' \
    --aws-sigv4 "aws:amz:$AWS_REGION:aws-external-anthropic" \
    --user "$AWS_ACCESS_KEY_ID:$AWS_SECRET_ACCESS_KEY" \
    -H "x-amz-security-token: $AWS_SESSION_TOKEN" \
    -H "anthropic-workspace-id: $ANTHROPIC_AWS_WORKSPACE_ID"
```

### Example (Google Cloud, Anthropic managed)

```bash
curl https://claude.googleapis.com/v1/projects/$ANTHROPIC_GOOGLE_CLOUD_PROJECT/locations/global/workspaces/$ANTHROPIC_GOOGLE_CLOUD_WORKSPACE_ID/invoke/v1/deployments/$DEPLOYMENT_ID/pause \
    -X POST \
    -H 'Content-Length: 0' \
    -H 'anthropic-version: 2026-10-21' \
    -H 'anthropic-beta: managed-agents-2026-04-01' \
    -H "Authorization: Bearer $(gcloud auth application-default print-access-token)"
```

## Unpause Deployment

**POST** `/v1/deployments/{deployment_id}/unpause`

Unpause Deployment

### Path parameters

- `deployment_id: string`

  Unique identifier of the deployment to unpause.

### Headers

- `"anthropic-version": optional string`

  The version of the Claude API you want to use.

  Read more about versioning and our version history [here](https://platform.claude.com/docs/en/api/versioning?sdk=http).

- `"anthropic-beta": optional array of AnthropicBeta`

  This endpoint is in beta: requests must send `managed-agents-2026-04-01` in this header.

  - `string`

  - `"computer-use-2024-10-22"`

  - `"computer-use-2025-01-24"`

  - `"output-128k-2025-02-19"`

  - `"mcp-client-2025-04-04"`

  - `"mcp-client-2025-11-20"`

  - `"dev-full-thinking-2025-05-14"`

  - `"interleaved-thinking-2025-05-14"`

  - `"code-execution-2025-05-22"`

  - `"context-1m-2025-08-07"`

  - `"context-management-2025-06-27"`

  - `"model-context-window-exceeded-2025-08-26"`

  - `"fast-mode-2026-02-01"`

  - `"output-300k-2026-03-24"`

  - `"user-profiles-2026-03-24"`

  - `"user-profiles-2026-08-18"`

  - `"user-profiles-2026-09-04"`

  - `"advisor-tool-2026-03-01"`

  - `"managed-agents-2026-04-01"`

  - `"dreaming-2026-04-21"`

  - `"thinking-token-count-2026-05-13"`

  - `"server-side-fallback-2026-06-01"`

  - `"server-side-fallback-2026-07-01"`

  - `"fallback-credit-2026-06-01"`

  - `"fallback-credit-2026-07-01"`

  - `"agent-memory-2026-07-22"`

  - `"mid-conversation-tool-changes-2026-07-01"`

  - `"compact-2026-01-12"`

  - `"computer-use-2025-11-24"`

  - `"mcp-tunnels-2026-06-22"`

  - `"structured-outputs-2025-11-13"`

  - `"task-budgets-2026-03-13"`

  - `"thinking-display-updates-2026-08-18"`

  - `"mid-conversation-output-config-2026-07-01"`

  - `"thinking-binding-controls-2026-08-01"`

  - `"mid-conversation-system-clear-at-2026-08-21"`

  - `"compact-2026-09-04"`

  - `"inline-tools-2026-09-15"`

  - `"mcp-client-2026-09-15"`

  - `"ce-plugins-2026-09-01"`

  - `"spend-limit-reads-2026-09-26"`

  - `"telemetry-destinations-2026-08-11"`

  - `"webhooks-2026-10-07"`

  - `"admin-user-sign-out-2026-10-08"`

  - `"message-threads-2026-08-12"`

  - `"analytics-usage-cost-2026-08-24"`

  - `"experimental-claude-tag-2026-10-21"`

  - `"admin-ip-allowlist-2026-10-22"`

  - `"ce-claude-code-managed-settings-2026-10-06"`

  - `"ce-connectors-2026-09-16"`

  - `"ce-project-tags-2026-10-09"`

  - `"efs-2026-10-01"`

  - `"google-managed-data-controls-2026-09-01"`

  - `"mcp-client-2026-11-21"`

  - `"platform-efs-attestation-2026-11-05"`

  - `"resumption-2026-10-08"`

  - `"thinking-display-titles-2026-12-01"`

  - `"user-profiles-billing-2026-10-01"`

- `"anthropic-workspace-id": optional string`

  Optional header to select the Workspace for this request. The value is a Workspace ID (for example, `wrkspc_011CZkZaBF1tNoB5wlCeusgy`).

  Only needed for credentials that can act on more than one Workspace. A credential that belongs to a specific Workspace may omit it; if sent, it must match that Workspace.

### Returns

- `BetaManagedAgentsDeployment object`

  A deployment is a configured instance of an agent — it binds the agent to everything needed to run it autonomously: an environment, credentials, initial events, and an optional schedule.

  - `type: "deployment"`

  - `id: string`

    Unique identifier for this deployment.

  - `agent: BetaManagedAgentsAgentReference`

    Reference to the agent this deployment runs, resolved to a concrete version.

    - `type: "agent"`

    - `id: string`

    - `version: number`

      format: int32

  - `archived_at: string or null`

    Time the deployment was archived. Null if not archived.

    format: date-time

  - `async_tools: BetaManagedAgentsSessionAsyncTools`

    Whether the agent can keep working and respond to messages while its tool calls run. Applies to each session created from this deployment.

    - `BetaManagedAgentsSessionAsyncToolsEnabled object`

      The agent can keep working while its tool calls run.

      - `type: "enabled"`

    - `BetaManagedAgentsSessionAsyncToolsDisabled object`

      The agent waits for the results of its tool calls before resuming work.

      - `type: "disabled"`

  - `created_at: string`

    Time the deployment was created.

    format: date-time

  - `description: string or null`

    Description of what the deployment does.

  - `environment_id: string`

    ID of the `environment` where sessions run.

  - `initial_events: array of BetaManagedAgentsDeploymentInitialEvent`

    Events sent to each session immediately after creation.

    - `BetaManagedAgentsDeploymentUserMessageEvent object`

      A user message sent to the session.

      - `type: "user.message"`

      - `content: array of BetaManagedAgentsTextBlock or BetaManagedAgentsImageBlock or BetaManagedAgentsDocumentBlock or BetaManagedAgentsRedactedBlock`

        Array of content blocks for the user message.

        - `BetaManagedAgentsTextBlock object`

          Regular text content.

          - `type: "text"`

          - `text: string`

            The text content.

            minLength: 1

        - `BetaManagedAgentsImageBlock object`

          Image content specified directly as base64 data or as a reference via a URL.

          - `type: "image"`

          - `source: BetaManagedAgentsBase64ImageSource or BetaManagedAgentsURLImageSource or BetaManagedAgentsFileImageSource`

            The source of the image data.

            - `BetaManagedAgentsBase64ImageSource object`

              Base64-encoded image data.

              - `type: "base64"`

              - `data: string`

                Base64-encoded image data.

                minLength: 1

              - `media_type: string`

                MIME type of the image (e.g., "image/png", "image/jpeg", "image/gif", "image/webp").

                minLength: 1

            - `BetaManagedAgentsURLImageSource object`

              Image referenced by URL.

              - `type: "url"`

              - `url: string`

                URL of the image to fetch.

                minLength: 1

            - `BetaManagedAgentsFileImageSource object`

              Image referenced by file ID.

              - `type: "file"`

              - `file_id: string`

                ID of a previously uploaded file.

                minLength: 1

        - `BetaManagedAgentsDocumentBlock object`

          Document content, either specified directly as base64 data, as text, or as a reference via a URL.

          - `type: "document"`

          - `source: BetaManagedAgentsBase64DocumentSource or BetaManagedAgentsPlainTextDocumentSource or BetaManagedAgentsURLDocumentSource or BetaManagedAgentsFileDocumentSource`

            The source of the document data.

            - `BetaManagedAgentsBase64DocumentSource object`

              Base64-encoded document data.

              - `type: "base64"`

              - `data: string`

                Base64-encoded document data.

                minLength: 1

              - `media_type: string`

                MIME type of the document (e.g., "application/pdf").

                minLength: 1

            - `BetaManagedAgentsPlainTextDocumentSource object`

              Plain text document content.

              - `type: "text"`

              - `data: string`

                The plain text content.

                minLength: 1

              - `media_type: "text/plain"`

                MIME type of the text content. Must be "text/plain".

            - `BetaManagedAgentsURLDocumentSource object`

              Document referenced by URL.

              - `type: "url"`

              - `url: string`

                URL of the document to fetch.

                minLength: 1

            - `BetaManagedAgentsFileDocumentSource object`

              Document referenced by file ID.

              - `type: "file"`

              - `file_id: string`

                ID of a previously uploaded file.

                minLength: 1

          - `context: optional string or null`

            Additional context about the document for the model.

          - `title: optional string or null`

            The title of the document.

        - `BetaManagedAgentsRedactedBlock object`

          Placeholder for content withheld by Anthropic model policy.

          - `type: "redacted"`

    - `BetaManagedAgentsDeploymentUserDefineOutcomeEvent object`

      An outcome the agent should work toward. The agent begins work on receipt.

      - `type: "user.define_outcome"`

      - `description: string`

        What the agent should produce. This is the task specification.

      - `rubric: BetaManagedAgentsFileRubric or BetaManagedAgentsTextRubric`

        How to grade the outcome. Text or file reference.

        - `BetaManagedAgentsFileRubric object`

          Rubric referenced by a file uploaded via the Files API.

          - `type: "file"`

          - `file_id: string`

            ID of the rubric file.

        - `BetaManagedAgentsTextRubric object`

          Rubric content provided inline as text.

          - `type: "text"`

          - `content: string`

            Rubric content. Plain text or markdown — the grader treats it as freeform text.

      - `max_iterations: optional number or null`

        Eval→revision cycles before giving up. Default 3, max 20.

        format: int32

    - `BetaManagedAgentsDeploymentSystemMessageEvent object`

      Privileged context for the accompanying turn and all subsequent turns, appended to the session's system context as a `role: "system"` turn rather than replacing the top-level system prompt.

      - `type: "system.message"`

      - `content: array of BetaManagedAgentsSystemContentBlock`

        System content blocks to append. Text-only.

        - `type: "text"`

        - `text: string`

          The text content.

          minLength: 1

  - `metadata: map[string]`

    Arbitrary key-value metadata. Maximum 16 pairs.

  - `name: string`

    Human-readable name.

  - `paused_reason: BetaManagedAgentsDeploymentPausedReason or null`

    Why the deployment is `paused`. Non-null exactly when `status` is `paused`; null otherwise.

    - `BetaManagedAgentsManualDeploymentPausedReason object`

      The caller invoked the pause endpoint on the deployment.

      - `type: "manual"`

    - `BetaManagedAgentsErrorDeploymentPausedReason object`

      A scheduled fire recorded a failed run whose error auto-pauses the deployment.

      - `type: "error"`

      - `error: BetaManagedAgentsDeploymentPausedReasonErrorObject`

        The failed run's error.

        - `BetaManagedAgentsEnvironmentArchivedDeploymentPausedReasonErrorObject object`

          The deployment's environment was archived.

          - `type: "environment_archived_error"`

        - `BetaManagedAgentsAgentArchivedDeploymentPausedReasonErrorObject object`

          The deployment's agent was archived.

          - `type: "agent_archived_error"`

        - `BetaManagedAgentsEnvironmentNotFoundDeploymentPausedReasonErrorObject object`

          The deployment's environment no longer exists.

          - `type: "environment_not_found_error"`

        - `BetaManagedAgentsVaultNotFoundDeploymentPausedReasonErrorObject object`

          A vault referenced by the deployment no longer exists.

          - `type: "vault_not_found_error"`

        - `BetaManagedAgentsFileNotFoundDeploymentPausedReasonErrorObject object`

          A file resource referenced by the deployment no longer exists.

          - `type: "file_not_found_error"`

        - `BetaManagedAgentsSessionResourceNotFoundDeploymentPausedReasonErrorObject object`

          A referenced resource no longer exists and its kind was not reported.

          - `type: "session_resource_not_found_error"`

        - `BetaManagedAgentsWorkspaceArchivedDeploymentPausedReasonErrorObject object`

          The deployment's workspace was archived.

          - `type: "workspace_archived_error"`

        - `BetaManagedAgentsOrganizationDisabledDeploymentPausedReasonErrorObject object`

          The deployment's organization is disabled.

          - `type: "organization_disabled_error"`

        - `BetaManagedAgentsMemoryStoreArchivedDeploymentPausedReasonErrorObject object`

          A memory store referenced by the deployment is archived.

          - `type: "memory_store_archived_error"`

        - `BetaManagedAgentsSkillNotFoundDeploymentPausedReasonErrorObject object`

          A skill referenced by the deployment's agent no longer exists.

          - `type: "skill_not_found_error"`

        - `BetaManagedAgentsVaultArchivedDeploymentPausedReasonErrorObject object`

          A vault referenced by the deployment is archived.

          - `type: "vault_archived_error"`

        - `BetaManagedAgentsUnknownDeploymentPausedReasonErrorObject object`

          An unrecognized error auto-paused the deployment. A fallback variant; matches a run whose `error.type` is `unknown_error`.

          - `type: "unknown_error"`

        - `BetaManagedAgentsSelfHostedResourcesUnsupportedDeploymentPausedReasonErrorObject object`

          The deployment configures resources, but its environment is self-hosted and cannot mount them.

          - `type: "self_hosted_resources_unsupported_error"`

        - `BetaManagedAgentsMCPEgressBlockedDeploymentPausedReasonErrorObject object`

          An MCP server host used by the deployment's agent is blocked by the environment's network policy.

          - `type: "mcp_egress_blocked_error"`

  - `resources: array of BetaManagedAgentsSessionResourceConfig`

    Resources attached to sessions created from this deployment. Echoes the input minus write-only credentials.

    - `BetaManagedAgentsGitHubRepositoryResourceConfig object`

      A GitHub repository mounted into each session's container. The authorization token is write-only and never returned.

      - `type: "github_repository"`

      - `url: string`

        Github URL of the repository

      - `checkout: optional BetaManagedAgentsBranchCheckout or BetaManagedAgentsCommitCheckout or null`

        Branch or commit to check out. Defaults to the repository's default branch.

        - `BetaManagedAgentsBranchCheckout object`

          - `type: "branch"`

          - `name: string`

            Branch name to check out.

            minLength: 1, maxLength: 255

        - `BetaManagedAgentsCommitCheckout object`

          - `type: "commit"`

          - `sha: string`

            Full commit SHA to check out.

            minLength: 7, maxLength: 64, pattern: ^[0-9a-fA-F]+$

      - `mount_path: optional string or null`

        Mount path in the container. Defaults to `/workspace/<repo-name>`.

    - `BetaManagedAgentsFileResourceConfig object`

      A file mounted into each session's container.

      - `type: "file"`

      - `file_id: string`

        ID of a previously uploaded file.

      - `mount_path: optional string or null`

        Mount path in the container. Defaults to `/mnt/session/uploads/<file_id>`.

    - `BetaManagedAgentsMemoryStoreResourceConfig object`

      A memory store attached to each session created from this deployment.

      - `type: "memory_store"`

      - `memory_store_id: string`

        The memory store ID (memstore_...). Must belong to the caller's organization and workspace.

      - `access: optional "read_write" or "read_only" or null`

        Access mode for the mounted store. Defaults to `read_write`. `read_only` mounts the store as a read-only filesystem.

        - `"read_write"`

        - `"read_only"`

      - `instructions: optional string or null`

        Per-attachment guidance for the agent on how to use this store. Rendered into the memory section of the system prompt. Max 4096 chars.

  - `schedule: BetaManagedAgentsSchedule or null`

    Recurring cron schedule. Presence enables scheduled execution; null means manual-only. Includes computed timestamps (next fire times, last run) on the cron variant.

    - `type: "cron"`

    - `expression: string`

      5-field POSIX cron expression: minute hour day-of-month month day-of-week (e.g., "0 9 * * 1-5" for weekdays at 9am). Day-of-week is 0-7 where 0 and 7 both mean Sunday. Extended cron syntax - seconds or year fields, and the special characters L, W, #, and ? - is not supported, nor are predefined shortcuts (@daily).

      minLength: 1, maxLength: 256

    - `timezone: string`

      IANA timezone identifier (e.g., "America/Los_Angeles", "UTC").

      minLength: 1

    - `last_run_at: optional string or null`

      Time the most recent scheduled run actually started. Null until one completes; preserved after the deployment is archived. Manual runs do not update this.

      format: date-time

    - `upcoming_runs_at: optional array of string`

      Up to 5 timestamps of upcoming cron occurrences. Non-empty for active and paused deployments (reflects what the schedule would do if unpaused); empty once the deployment is archived (`archived_at` set). Each fire is offset by a small per-schedule jitter, so a run will actually start at or shortly after its listed time.

  - `status: BetaManagedAgentsDeploymentStatus`

    Computed status of the deployment: `active` or `paused`. Archived deployments report `active` with `archived_at` set.

    - `"active"`

      The deployment is active and can run sessions. Archived deployments also report this status; check `archived_at` to distinguish them.

    - `"paused"`

      The deployment is paused. Autonomous triggers are suppressed; manual runs are still permitted.

  - `updated_at: string`

    Time the deployment was last updated.

    format: date-time

  - `vault_ids: array of string`

    Vault IDs supplying stored credentials for sessions created from this deployment.

  - `budget: optional BetaManagedAgentsBudgetLimit or null`

    Spend ceiling stamped onto each session created from this deployment. Absent when no budget is set.

    - `type: "limit"`

    - `max_list_cost: BetaMonetaryAmount`

      Maximum list cost the session may accrue. List price is used regardless of any negotiated discount, so the cap fires at or before the actual charge.

      - `amount: string`

        Amount in minor units of the currency, as an integer decimal string with no leading zeros: "2500" is $25.00 and "50" is fifty cents. A string rather than a number so no float rounding is ever applied.

        maxLength: 19, pattern: ^(0|[1-9]\d*)$

      - `currency: BetaCurrency`

        Uppercase ISO-4217 currency code. `USD` is the only currency currently supported; the accepted set is closed and grows only when a new currency is priced.

### Example

```bash
curl https://api.anthropic.com/v1/deployments/$DEPLOYMENT_ID/unpause \
    -X POST \
    -H 'Content-Length: 0' \
    -H 'anthropic-version: 2026-10-21' \
    -H 'anthropic-beta: managed-agents-2026-04-01' \
    -H "Authorization: Bearer $ANTHROPIC_API_KEY"
```

#### Response (200)

```json
{
  "id": "depl_011CZkZcDH3vPqd7xnEfwTai",
  "agent": {
    "id": "agent_011CZkYpogX7uDKUyvBTophP",
    "type": "agent",
    "version": 1
  },
  "archived_at": null,
  "async_tools": {
    "type": "disabled"
  },
  "created_at": "2026-03-15T10:00:00Z",
  "description": "Compiles yesterday's orders into a report every weekday morning.",
  "environment_id": "env_011CZkZ9X2dpNyB7HsEFoRfW",
  "initial_events": [
    {
      "content": [
        {
          "text": "Compile yesterday's orders into report.md.",
          "type": "text"
        }
      ],
      "type": "user.message"
    }
  ],
  "metadata": {},
  "name": "Daily order report",
  "paused_reason": null,
  "resources": [],
  "schedule": {
    "expression": "0 9 * * 1-5",
    "timezone": "America/Los_Angeles",
    "type": "cron",
    "last_run_at": "2026-03-16T16:00:09Z",
    "upcoming_runs_at": [
      "2026-03-17T16:00:00Z",
      "2026-03-18T16:00:00Z"
    ]
  },
  "status": "active",
  "type": "deployment",
  "updated_at": "2026-03-15T10:00:00Z",
  "vault_ids": [
    "vlt_011CZkZDLs7fYzm1hXNPeRjv"
  ],
  "budget": {
    "max_list_cost": {
      "amount": "2500",
      "currency": "USD"
    },
    "type": "limit"
  }
}
```

### Example (Claude Platform on AWS)

```bash
curl https://aws-external-anthropic.$AWS_REGION.api.aws/v1/deployments/$DEPLOYMENT_ID/unpause \
    -X POST \
    -H 'anthropic-version: 2026-10-21' \
    -H 'anthropic-beta: managed-agents-2026-04-01' \
    --aws-sigv4 "aws:amz:$AWS_REGION:aws-external-anthropic" \
    --user "$AWS_ACCESS_KEY_ID:$AWS_SECRET_ACCESS_KEY" \
    -H "x-amz-security-token: $AWS_SESSION_TOKEN" \
    -H "anthropic-workspace-id: $ANTHROPIC_AWS_WORKSPACE_ID"
```

### Example (Google Cloud, Anthropic managed)

```bash
curl https://claude.googleapis.com/v1/projects/$ANTHROPIC_GOOGLE_CLOUD_PROJECT/locations/global/workspaces/$ANTHROPIC_GOOGLE_CLOUD_WORKSPACE_ID/invoke/v1/deployments/$DEPLOYMENT_ID/unpause \
    -X POST \
    -H 'Content-Length: 0' \
    -H 'anthropic-version: 2026-10-21' \
    -H 'anthropic-beta: managed-agents-2026-04-01' \
    -H "Authorization: Bearer $(gcloud auth application-default print-access-token)"
```

## Domain types

### Beta Managed Agents Agent Archived Deployment Paused Reason Error Object

- `BetaManagedAgentsAgentArchivedDeploymentPausedReasonErrorObject object`

  The deployment's agent was archived.

  - `type: "agent_archived_error"`

### Beta Managed Agents Cron Schedule

- `BetaManagedAgentsCronSchedule object`

  5-field POSIX cron schedule with computed runtime timestamps.

  - `type: "cron"`

  - `expression: string`

    5-field POSIX cron expression: minute hour day-of-month month day-of-week (e.g., "0 9 * * 1-5" for weekdays at 9am). Day-of-week is 0-7 where 0 and 7 both mean Sunday. Extended cron syntax - seconds or year fields, and the special characters L, W, #, and ? - is not supported, nor are predefined shortcuts (@daily).

    minLength: 1, maxLength: 256

  - `timezone: string`

    IANA timezone identifier (e.g., "America/Los_Angeles", "UTC").

    minLength: 1

  - `last_run_at: optional string or null`

    Time the most recent scheduled run actually started. Null until one completes; preserved after the deployment is archived. Manual runs do not update this.

    format: date-time

  - `upcoming_runs_at: optional array of string`

    Up to 5 timestamps of upcoming cron occurrences. Non-empty for active and paused deployments (reflects what the schedule would do if unpaused); empty once the deployment is archived (`archived_at` set). Each fire is offset by a small per-schedule jitter, so a run will actually start at or shortly after its listed time.

### Beta Managed Agents Cron Schedule Params

- `BetaManagedAgentsCronScheduleParams object`

  5-field POSIX cron schedule. Literal wall-clock matching in the configured timezone.

  - `type: "cron"`

  - `expression: string`

    5-field POSIX cron expression: minute hour day-of-month month day-of-week (e.g., "0 9 * * 1-5" for weekdays at 9am). Day-of-week is 0-7 where 0 and 7 both mean Sunday. Extended cron syntax - seconds or year fields, and the special characters L, W, #, and ? - is not supported, nor are predefined shortcuts (@daily).

    minLength: 1, maxLength: 256

  - `timezone: string`

    Required. IANA timezone identifier (e.g., "America/Los_Angeles", "UTC"). Validated against the IANA timezone database.

    minLength: 1

### Beta Managed Agents Deployment

- `BetaManagedAgentsDeployment object`

  A deployment is a configured instance of an agent — it binds the agent to everything needed to run it autonomously: an environment, credentials, initial events, and an optional schedule.

  - `type: "deployment"`

  - `id: string`

    Unique identifier for this deployment.

  - `agent: BetaManagedAgentsAgentReference`

    Reference to the agent this deployment runs, resolved to a concrete version.

    - `type: "agent"`

    - `id: string`

    - `version: number`

      format: int32

  - `archived_at: string or null`

    Time the deployment was archived. Null if not archived.

    format: date-time

  - `async_tools: BetaManagedAgentsSessionAsyncTools`

    Whether the agent can keep working and respond to messages while its tool calls run. Applies to each session created from this deployment.

    - `BetaManagedAgentsSessionAsyncToolsEnabled object`

      The agent can keep working while its tool calls run.

      - `type: "enabled"`

    - `BetaManagedAgentsSessionAsyncToolsDisabled object`

      The agent waits for the results of its tool calls before resuming work.

      - `type: "disabled"`

  - `created_at: string`

    Time the deployment was created.

    format: date-time

  - `description: string or null`

    Description of what the deployment does.

  - `environment_id: string`

    ID of the `environment` where sessions run.

  - `initial_events: array of BetaManagedAgentsDeploymentInitialEvent`

    Events sent to each session immediately after creation.

    - `BetaManagedAgentsDeploymentUserMessageEvent object`

      A user message sent to the session.

      - `type: "user.message"`

      - `content: array of BetaManagedAgentsTextBlock or BetaManagedAgentsImageBlock or BetaManagedAgentsDocumentBlock or BetaManagedAgentsRedactedBlock`

        Array of content blocks for the user message.

        - `BetaManagedAgentsTextBlock object`

          Regular text content.

          - `type: "text"`

          - `text: string`

            The text content.

            minLength: 1

        - `BetaManagedAgentsImageBlock object`

          Image content specified directly as base64 data or as a reference via a URL.

          - `type: "image"`

          - `source: BetaManagedAgentsBase64ImageSource or BetaManagedAgentsURLImageSource or BetaManagedAgentsFileImageSource`

            The source of the image data.

            - `BetaManagedAgentsBase64ImageSource object`

              Base64-encoded image data.

              - `type: "base64"`

              - `data: string`

                Base64-encoded image data.

                minLength: 1

              - `media_type: string`

                MIME type of the image (e.g., "image/png", "image/jpeg", "image/gif", "image/webp").

                minLength: 1

            - `BetaManagedAgentsURLImageSource object`

              Image referenced by URL.

              - `type: "url"`

              - `url: string`

                URL of the image to fetch.

                minLength: 1

            - `BetaManagedAgentsFileImageSource object`

              Image referenced by file ID.

              - `type: "file"`

              - `file_id: string`

                ID of a previously uploaded file.

                minLength: 1

        - `BetaManagedAgentsDocumentBlock object`

          Document content, either specified directly as base64 data, as text, or as a reference via a URL.

          - `type: "document"`

          - `source: BetaManagedAgentsBase64DocumentSource or BetaManagedAgentsPlainTextDocumentSource or BetaManagedAgentsURLDocumentSource or BetaManagedAgentsFileDocumentSource`

            The source of the document data.

            - `BetaManagedAgentsBase64DocumentSource object`

              Base64-encoded document data.

              - `type: "base64"`

              - `data: string`

                Base64-encoded document data.

                minLength: 1

              - `media_type: string`

                MIME type of the document (e.g., "application/pdf").

                minLength: 1

            - `BetaManagedAgentsPlainTextDocumentSource object`

              Plain text document content.

              - `type: "text"`

              - `data: string`

                The plain text content.

                minLength: 1

              - `media_type: "text/plain"`

                MIME type of the text content. Must be "text/plain".

            - `BetaManagedAgentsURLDocumentSource object`

              Document referenced by URL.

              - `type: "url"`

              - `url: string`

                URL of the document to fetch.

                minLength: 1

            - `BetaManagedAgentsFileDocumentSource object`

              Document referenced by file ID.

              - `type: "file"`

              - `file_id: string`

                ID of a previously uploaded file.

                minLength: 1

          - `context: optional string or null`

            Additional context about the document for the model.

          - `title: optional string or null`

            The title of the document.

        - `BetaManagedAgentsRedactedBlock object`

          Placeholder for content withheld by Anthropic model policy.

          - `type: "redacted"`

    - `BetaManagedAgentsDeploymentUserDefineOutcomeEvent object`

      An outcome the agent should work toward. The agent begins work on receipt.

      - `type: "user.define_outcome"`

      - `description: string`

        What the agent should produce. This is the task specification.

      - `rubric: BetaManagedAgentsFileRubric or BetaManagedAgentsTextRubric`

        How to grade the outcome. Text or file reference.

        - `BetaManagedAgentsFileRubric object`

          Rubric referenced by a file uploaded via the Files API.

          - `type: "file"`

          - `file_id: string`

            ID of the rubric file.

        - `BetaManagedAgentsTextRubric object`

          Rubric content provided inline as text.

          - `type: "text"`

          - `content: string`

            Rubric content. Plain text or markdown — the grader treats it as freeform text.

      - `max_iterations: optional number or null`

        Eval→revision cycles before giving up. Default 3, max 20.

        format: int32

    - `BetaManagedAgentsDeploymentSystemMessageEvent object`

      Privileged context for the accompanying turn and all subsequent turns, appended to the session's system context as a `role: "system"` turn rather than replacing the top-level system prompt.

      - `type: "system.message"`

      - `content: array of BetaManagedAgentsSystemContentBlock`

        System content blocks to append. Text-only.

        - `type: "text"`

        - `text: string`

          The text content.

          minLength: 1

  - `metadata: map[string]`

    Arbitrary key-value metadata. Maximum 16 pairs.

  - `name: string`

    Human-readable name.

  - `paused_reason: BetaManagedAgentsDeploymentPausedReason or null`

    Why the deployment is `paused`. Non-null exactly when `status` is `paused`; null otherwise.

    - `BetaManagedAgentsManualDeploymentPausedReason object`

      The caller invoked the pause endpoint on the deployment.

      - `type: "manual"`

    - `BetaManagedAgentsErrorDeploymentPausedReason object`

      A scheduled fire recorded a failed run whose error auto-pauses the deployment.

      - `type: "error"`

      - `error: BetaManagedAgentsDeploymentPausedReasonErrorObject`

        The failed run's error.

        - `BetaManagedAgentsEnvironmentArchivedDeploymentPausedReasonErrorObject object`

          The deployment's environment was archived.

          - `type: "environment_archived_error"`

        - `BetaManagedAgentsAgentArchivedDeploymentPausedReasonErrorObject object`

          The deployment's agent was archived.

          - `type: "agent_archived_error"`

        - `BetaManagedAgentsEnvironmentNotFoundDeploymentPausedReasonErrorObject object`

          The deployment's environment no longer exists.

          - `type: "environment_not_found_error"`

        - `BetaManagedAgentsVaultNotFoundDeploymentPausedReasonErrorObject object`

          A vault referenced by the deployment no longer exists.

          - `type: "vault_not_found_error"`

        - `BetaManagedAgentsFileNotFoundDeploymentPausedReasonErrorObject object`

          A file resource referenced by the deployment no longer exists.

          - `type: "file_not_found_error"`

        - `BetaManagedAgentsSessionResourceNotFoundDeploymentPausedReasonErrorObject object`

          A referenced resource no longer exists and its kind was not reported.

          - `type: "session_resource_not_found_error"`

        - `BetaManagedAgentsWorkspaceArchivedDeploymentPausedReasonErrorObject object`

          The deployment's workspace was archived.

          - `type: "workspace_archived_error"`

        - `BetaManagedAgentsOrganizationDisabledDeploymentPausedReasonErrorObject object`

          The deployment's organization is disabled.

          - `type: "organization_disabled_error"`

        - `BetaManagedAgentsMemoryStoreArchivedDeploymentPausedReasonErrorObject object`

          A memory store referenced by the deployment is archived.

          - `type: "memory_store_archived_error"`

        - `BetaManagedAgentsSkillNotFoundDeploymentPausedReasonErrorObject object`

          A skill referenced by the deployment's agent no longer exists.

          - `type: "skill_not_found_error"`

        - `BetaManagedAgentsVaultArchivedDeploymentPausedReasonErrorObject object`

          A vault referenced by the deployment is archived.

          - `type: "vault_archived_error"`

        - `BetaManagedAgentsUnknownDeploymentPausedReasonErrorObject object`

          An unrecognized error auto-paused the deployment. A fallback variant; matches a run whose `error.type` is `unknown_error`.

          - `type: "unknown_error"`

        - `BetaManagedAgentsSelfHostedResourcesUnsupportedDeploymentPausedReasonErrorObject object`

          The deployment configures resources, but its environment is self-hosted and cannot mount them.

          - `type: "self_hosted_resources_unsupported_error"`

        - `BetaManagedAgentsMCPEgressBlockedDeploymentPausedReasonErrorObject object`

          An MCP server host used by the deployment's agent is blocked by the environment's network policy.

          - `type: "mcp_egress_blocked_error"`

  - `resources: array of BetaManagedAgentsSessionResourceConfig`

    Resources attached to sessions created from this deployment. Echoes the input minus write-only credentials.

    - `BetaManagedAgentsGitHubRepositoryResourceConfig object`

      A GitHub repository mounted into each session's container. The authorization token is write-only and never returned.

      - `type: "github_repository"`

      - `url: string`

        Github URL of the repository

      - `checkout: optional BetaManagedAgentsBranchCheckout or BetaManagedAgentsCommitCheckout or null`

        Branch or commit to check out. Defaults to the repository's default branch.

        - `BetaManagedAgentsBranchCheckout object`

          - `type: "branch"`

          - `name: string`

            Branch name to check out.

            minLength: 1, maxLength: 255

        - `BetaManagedAgentsCommitCheckout object`

          - `type: "commit"`

          - `sha: string`

            Full commit SHA to check out.

            minLength: 7, maxLength: 64, pattern: ^[0-9a-fA-F]+$

      - `mount_path: optional string or null`

        Mount path in the container. Defaults to `/workspace/<repo-name>`.

    - `BetaManagedAgentsFileResourceConfig object`

      A file mounted into each session's container.

      - `type: "file"`

      - `file_id: string`

        ID of a previously uploaded file.

      - `mount_path: optional string or null`

        Mount path in the container. Defaults to `/mnt/session/uploads/<file_id>`.

    - `BetaManagedAgentsMemoryStoreResourceConfig object`

      A memory store attached to each session created from this deployment.

      - `type: "memory_store"`

      - `memory_store_id: string`

        The memory store ID (memstore_...). Must belong to the caller's organization and workspace.

      - `access: optional "read_write" or "read_only" or null`

        Access mode for the mounted store. Defaults to `read_write`. `read_only` mounts the store as a read-only filesystem.

        - `"read_write"`

        - `"read_only"`

      - `instructions: optional string or null`

        Per-attachment guidance for the agent on how to use this store. Rendered into the memory section of the system prompt. Max 4096 chars.

  - `schedule: BetaManagedAgentsSchedule or null`

    Recurring cron schedule. Presence enables scheduled execution; null means manual-only. Includes computed timestamps (next fire times, last run) on the cron variant.

    - `type: "cron"`

    - `expression: string`

      5-field POSIX cron expression: minute hour day-of-month month day-of-week (e.g., "0 9 * * 1-5" for weekdays at 9am). Day-of-week is 0-7 where 0 and 7 both mean Sunday. Extended cron syntax - seconds or year fields, and the special characters L, W, #, and ? - is not supported, nor are predefined shortcuts (@daily).

      minLength: 1, maxLength: 256

    - `timezone: string`

      IANA timezone identifier (e.g., "America/Los_Angeles", "UTC").

      minLength: 1

    - `last_run_at: optional string or null`

      Time the most recent scheduled run actually started. Null until one completes; preserved after the deployment is archived. Manual runs do not update this.

      format: date-time

    - `upcoming_runs_at: optional array of string`

      Up to 5 timestamps of upcoming cron occurrences. Non-empty for active and paused deployments (reflects what the schedule would do if unpaused); empty once the deployment is archived (`archived_at` set). Each fire is offset by a small per-schedule jitter, so a run will actually start at or shortly after its listed time.

  - `status: BetaManagedAgentsDeploymentStatus`

    Computed status of the deployment: `active` or `paused`. Archived deployments report `active` with `archived_at` set.

    - `"active"`

      The deployment is active and can run sessions. Archived deployments also report this status; check `archived_at` to distinguish them.

    - `"paused"`

      The deployment is paused. Autonomous triggers are suppressed; manual runs are still permitted.

  - `updated_at: string`

    Time the deployment was last updated.

    format: date-time

  - `vault_ids: array of string`

    Vault IDs supplying stored credentials for sessions created from this deployment.

  - `budget: optional BetaManagedAgentsBudgetLimit or null`

    Spend ceiling stamped onto each session created from this deployment. Absent when no budget is set.

    - `type: "limit"`

    - `max_list_cost: BetaMonetaryAmount`

      Maximum list cost the session may accrue. List price is used regardless of any negotiated discount, so the cap fires at or before the actual charge.

      - `amount: string`

        Amount in minor units of the currency, as an integer decimal string with no leading zeros: "2500" is $25.00 and "50" is fifty cents. A string rather than a number so no float rounding is ever applied.

        maxLength: 19, pattern: ^(0|[1-9]\d*)$

      - `currency: BetaCurrency`

        Uppercase ISO-4217 currency code. `USD` is the only currency currently supported; the accepted set is closed and grows only when a new currency is priced.

### Beta Managed Agents Deployment Initial Event

- `BetaManagedAgentsDeploymentInitialEvent = BetaManagedAgentsDeploymentUserMessageEvent or BetaManagedAgentsDeploymentUserDefineOutcomeEvent or BetaManagedAgentsDeploymentSystemMessageEvent`

  An event sent to a session immediately after it is created. Supports `user.message`, `user.define_outcome`, and `system.message`.

  - `BetaManagedAgentsDeploymentUserMessageEvent object`

    A user message sent to the session.

    - `type: "user.message"`

    - `content: array of BetaManagedAgentsTextBlock or BetaManagedAgentsImageBlock or BetaManagedAgentsDocumentBlock or BetaManagedAgentsRedactedBlock`

      Array of content blocks for the user message.

      - `BetaManagedAgentsTextBlock object`

        Regular text content.

        - `type: "text"`

        - `text: string`

          The text content.

          minLength: 1

      - `BetaManagedAgentsImageBlock object`

        Image content specified directly as base64 data or as a reference via a URL.

        - `type: "image"`

        - `source: BetaManagedAgentsBase64ImageSource or BetaManagedAgentsURLImageSource or BetaManagedAgentsFileImageSource`

          The source of the image data.

          - `BetaManagedAgentsBase64ImageSource object`

            Base64-encoded image data.

            - `type: "base64"`

            - `data: string`

              Base64-encoded image data.

              minLength: 1

            - `media_type: string`

              MIME type of the image (e.g., "image/png", "image/jpeg", "image/gif", "image/webp").

              minLength: 1

          - `BetaManagedAgentsURLImageSource object`

            Image referenced by URL.

            - `type: "url"`

            - `url: string`

              URL of the image to fetch.

              minLength: 1

          - `BetaManagedAgentsFileImageSource object`

            Image referenced by file ID.

            - `type: "file"`

            - `file_id: string`

              ID of a previously uploaded file.

              minLength: 1

      - `BetaManagedAgentsDocumentBlock object`

        Document content, either specified directly as base64 data, as text, or as a reference via a URL.

        - `type: "document"`

        - `source: BetaManagedAgentsBase64DocumentSource or BetaManagedAgentsPlainTextDocumentSource or BetaManagedAgentsURLDocumentSource or BetaManagedAgentsFileDocumentSource`

          The source of the document data.

          - `BetaManagedAgentsBase64DocumentSource object`

            Base64-encoded document data.

            - `type: "base64"`

            - `data: string`

              Base64-encoded document data.

              minLength: 1

            - `media_type: string`

              MIME type of the document (e.g., "application/pdf").

              minLength: 1

          - `BetaManagedAgentsPlainTextDocumentSource object`

            Plain text document content.

            - `type: "text"`

            - `data: string`

              The plain text content.

              minLength: 1

            - `media_type: "text/plain"`

              MIME type of the text content. Must be "text/plain".

          - `BetaManagedAgentsURLDocumentSource object`

            Document referenced by URL.

            - `type: "url"`

            - `url: string`

              URL of the document to fetch.

              minLength: 1

          - `BetaManagedAgentsFileDocumentSource object`

            Document referenced by file ID.

            - `type: "file"`

            - `file_id: string`

              ID of a previously uploaded file.

              minLength: 1

        - `context: optional string or null`

          Additional context about the document for the model.

        - `title: optional string or null`

          The title of the document.

      - `BetaManagedAgentsRedactedBlock object`

        Placeholder for content withheld by Anthropic model policy.

        - `type: "redacted"`

  - `BetaManagedAgentsDeploymentUserDefineOutcomeEvent object`

    An outcome the agent should work toward. The agent begins work on receipt.

    - `type: "user.define_outcome"`

    - `description: string`

      What the agent should produce. This is the task specification.

    - `rubric: BetaManagedAgentsFileRubric or BetaManagedAgentsTextRubric`

      How to grade the outcome. Text or file reference.

      - `BetaManagedAgentsFileRubric object`

        Rubric referenced by a file uploaded via the Files API.

        - `type: "file"`

        - `file_id: string`

          ID of the rubric file.

      - `BetaManagedAgentsTextRubric object`

        Rubric content provided inline as text.

        - `type: "text"`

        - `content: string`

          Rubric content. Plain text or markdown — the grader treats it as freeform text.

    - `max_iterations: optional number or null`

      Eval→revision cycles before giving up. Default 3, max 20.

      format: int32

  - `BetaManagedAgentsDeploymentSystemMessageEvent object`

    Privileged context for the accompanying turn and all subsequent turns, appended to the session's system context as a `role: "system"` turn rather than replacing the top-level system prompt.

    - `type: "system.message"`

    - `content: array of BetaManagedAgentsSystemContentBlock`

      System content blocks to append. Text-only.

      - `type: "text"`

      - `text: string`

        The text content.

        minLength: 1

### Beta Managed Agents Deployment Initial Event Params

- `BetaManagedAgentsDeploymentInitialEventParams = BetaManagedAgentsUserMessageEventParams or BetaManagedAgentsUserDefineOutcomeEventParams or BetaManagedAgentsSystemMessageEventParams`

  An event sent to a session immediately after it is created. Supports `user.message`, `user.define_outcome`, and `system.message`.

  - `BetaManagedAgentsUserMessageEventParams object`

    Parameters for sending a user message to the session.

    - `type: "user.message"`

    - `content: array of BetaManagedAgentsTextBlock or BetaManagedAgentsImageBlock or BetaManagedAgentsDocumentBlock or BetaManagedAgentsRedactedBlock`

      Array of content blocks for the user message.

      - `BetaManagedAgentsTextBlock object`

        Regular text content.

        - `type: "text"`

        - `text: string`

          The text content.

          minLength: 1

      - `BetaManagedAgentsImageBlock object`

        Image content specified directly as base64 data or as a reference via a URL.

        - `type: "image"`

        - `source: BetaManagedAgentsBase64ImageSource or BetaManagedAgentsURLImageSource or BetaManagedAgentsFileImageSource`

          The source of the image data.

          - `BetaManagedAgentsBase64ImageSource object`

            Base64-encoded image data.

            - `type: "base64"`

            - `data: string`

              Base64-encoded image data.

              minLength: 1

            - `media_type: string`

              MIME type of the image (e.g., "image/png", "image/jpeg", "image/gif", "image/webp").

              minLength: 1

          - `BetaManagedAgentsURLImageSource object`

            Image referenced by URL.

            - `type: "url"`

            - `url: string`

              URL of the image to fetch.

              minLength: 1

          - `BetaManagedAgentsFileImageSource object`

            Image referenced by file ID.

            - `type: "file"`

            - `file_id: string`

              ID of a previously uploaded file.

              minLength: 1

      - `BetaManagedAgentsDocumentBlock object`

        Document content, either specified directly as base64 data, as text, or as a reference via a URL.

        - `type: "document"`

        - `source: BetaManagedAgentsBase64DocumentSource or BetaManagedAgentsPlainTextDocumentSource or BetaManagedAgentsURLDocumentSource or BetaManagedAgentsFileDocumentSource`

          The source of the document data.

          - `BetaManagedAgentsBase64DocumentSource object`

            Base64-encoded document data.

            - `type: "base64"`

            - `data: string`

              Base64-encoded document data.

              minLength: 1

            - `media_type: string`

              MIME type of the document (e.g., "application/pdf").

              minLength: 1

          - `BetaManagedAgentsPlainTextDocumentSource object`

            Plain text document content.

            - `type: "text"`

            - `data: string`

              The plain text content.

              minLength: 1

            - `media_type: "text/plain"`

              MIME type of the text content. Must be "text/plain".

          - `BetaManagedAgentsURLDocumentSource object`

            Document referenced by URL.

            - `type: "url"`

            - `url: string`

              URL of the document to fetch.

              minLength: 1

          - `BetaManagedAgentsFileDocumentSource object`

            Document referenced by file ID.

            - `type: "file"`

            - `file_id: string`

              ID of a previously uploaded file.

              minLength: 1

        - `context: optional string or null`

          Additional context about the document for the model.

        - `title: optional string or null`

          The title of the document.

      - `BetaManagedAgentsRedactedBlock object`

        Placeholder for content withheld by Anthropic model policy.

        - `type: "redacted"`

  - `BetaManagedAgentsUserDefineOutcomeEventParams object`

    Parameters for defining an outcome the agent should work toward. The agent begins work on receipt.

    - `type: "user.define_outcome"`

    - `description: string`

      What the agent should produce. This is the task specification.

    - `rubric: BetaManagedAgentsFileRubricParams or BetaManagedAgentsTextRubricParams`

      How to grade the outcome. Text or file reference.

      - `BetaManagedAgentsFileRubricParams object`

        Rubric referenced by a file uploaded via the Files API.

        - `type: "file"`

        - `file_id: string`

          ID of the rubric file.

      - `BetaManagedAgentsTextRubricParams object`

        Rubric content provided inline as text.

        - `type: "text"`

        - `content: string`

          Rubric content. Plain text or markdown — the grader treats it as freeform text. Maximum 262144 characters.

          maxLength: 262144

    - `max_iterations: optional number or null`

      Eval→revision cycles before giving up. Default 3, max 20.

      format: int32

  - `BetaManagedAgentsSystemMessageEventParams object`

    Privileged context for the accompanying turn and all subsequent turns, appended to the session's system context as a `role: "system"` turn rather than replacing the top-level system prompt. At most one per request: it must be the final event and immediately follow the `user.message`, `user.tool_result`, or `user.custom_tool_result` it accompanies. Only supported on models that accept mid-conversation system messages.

    - `type: "system.message"`

    - `content: array of BetaManagedAgentsSystemContentBlock`

      System content blocks to append. Text-only.

      - `type: "text"`

      - `text: string`

        The text content.

        minLength: 1

### Beta Managed Agents Deployment Paused Reason

- `BetaManagedAgentsDeploymentPausedReason = BetaManagedAgentsManualDeploymentPausedReason or BetaManagedAgentsErrorDeploymentPausedReason`

  Why a deployment is paused. Non-null exactly when `status` is `paused`.

  - `BetaManagedAgentsManualDeploymentPausedReason object`

    The caller invoked the pause endpoint on the deployment.

    - `type: "manual"`

  - `BetaManagedAgentsErrorDeploymentPausedReason object`

    A scheduled fire recorded a failed run whose error auto-pauses the deployment.

    - `type: "error"`

    - `error: BetaManagedAgentsDeploymentPausedReasonErrorObject`

      The failed run's error.

      - `BetaManagedAgentsEnvironmentArchivedDeploymentPausedReasonErrorObject object`

        The deployment's environment was archived.

        - `type: "environment_archived_error"`

      - `BetaManagedAgentsAgentArchivedDeploymentPausedReasonErrorObject object`

        The deployment's agent was archived.

        - `type: "agent_archived_error"`

      - `BetaManagedAgentsEnvironmentNotFoundDeploymentPausedReasonErrorObject object`

        The deployment's environment no longer exists.

        - `type: "environment_not_found_error"`

      - `BetaManagedAgentsVaultNotFoundDeploymentPausedReasonErrorObject object`

        A vault referenced by the deployment no longer exists.

        - `type: "vault_not_found_error"`

      - `BetaManagedAgentsFileNotFoundDeploymentPausedReasonErrorObject object`

        A file resource referenced by the deployment no longer exists.

        - `type: "file_not_found_error"`

      - `BetaManagedAgentsSessionResourceNotFoundDeploymentPausedReasonErrorObject object`

        A referenced resource no longer exists and its kind was not reported.

        - `type: "session_resource_not_found_error"`

      - `BetaManagedAgentsWorkspaceArchivedDeploymentPausedReasonErrorObject object`

        The deployment's workspace was archived.

        - `type: "workspace_archived_error"`

      - `BetaManagedAgentsOrganizationDisabledDeploymentPausedReasonErrorObject object`

        The deployment's organization is disabled.

        - `type: "organization_disabled_error"`

      - `BetaManagedAgentsMemoryStoreArchivedDeploymentPausedReasonErrorObject object`

        A memory store referenced by the deployment is archived.

        - `type: "memory_store_archived_error"`

      - `BetaManagedAgentsSkillNotFoundDeploymentPausedReasonErrorObject object`

        A skill referenced by the deployment's agent no longer exists.

        - `type: "skill_not_found_error"`

      - `BetaManagedAgentsVaultArchivedDeploymentPausedReasonErrorObject object`

        A vault referenced by the deployment is archived.

        - `type: "vault_archived_error"`

      - `BetaManagedAgentsUnknownDeploymentPausedReasonErrorObject object`

        An unrecognized error auto-paused the deployment. A fallback variant; matches a run whose `error.type` is `unknown_error`.

        - `type: "unknown_error"`

      - `BetaManagedAgentsSelfHostedResourcesUnsupportedDeploymentPausedReasonErrorObject object`

        The deployment configures resources, but its environment is self-hosted and cannot mount them.

        - `type: "self_hosted_resources_unsupported_error"`

      - `BetaManagedAgentsMCPEgressBlockedDeploymentPausedReasonErrorObject object`

        An MCP server host used by the deployment's agent is blocked by the environment's network policy.

        - `type: "mcp_egress_blocked_error"`

### Beta Managed Agents Deployment Paused Reason Error Object

- `BetaManagedAgentsDeploymentPausedReasonErrorObject = BetaManagedAgentsEnvironmentArchivedDeploymentPausedReasonErrorObject or BetaManagedAgentsAgentArchivedDeploymentPausedReasonErrorObject or BetaManagedAgentsEnvironmentNotFoundDeploymentPausedReasonErrorObject or 11 more`

  The error that triggered an auto-pause. Matches the failed run's `error.type`.

  - `BetaManagedAgentsEnvironmentArchivedDeploymentPausedReasonErrorObject object`

    The deployment's environment was archived.

    - `type: "environment_archived_error"`

  - `BetaManagedAgentsAgentArchivedDeploymentPausedReasonErrorObject object`

    The deployment's agent was archived.

    - `type: "agent_archived_error"`

  - `BetaManagedAgentsEnvironmentNotFoundDeploymentPausedReasonErrorObject object`

    The deployment's environment no longer exists.

    - `type: "environment_not_found_error"`

  - `BetaManagedAgentsVaultNotFoundDeploymentPausedReasonErrorObject object`

    A vault referenced by the deployment no longer exists.

    - `type: "vault_not_found_error"`

  - `BetaManagedAgentsFileNotFoundDeploymentPausedReasonErrorObject object`

    A file resource referenced by the deployment no longer exists.

    - `type: "file_not_found_error"`

  - `BetaManagedAgentsSessionResourceNotFoundDeploymentPausedReasonErrorObject object`

    A referenced resource no longer exists and its kind was not reported.

    - `type: "session_resource_not_found_error"`

  - `BetaManagedAgentsWorkspaceArchivedDeploymentPausedReasonErrorObject object`

    The deployment's workspace was archived.

    - `type: "workspace_archived_error"`

  - `BetaManagedAgentsOrganizationDisabledDeploymentPausedReasonErrorObject object`

    The deployment's organization is disabled.

    - `type: "organization_disabled_error"`

  - `BetaManagedAgentsMemoryStoreArchivedDeploymentPausedReasonErrorObject object`

    A memory store referenced by the deployment is archived.

    - `type: "memory_store_archived_error"`

  - `BetaManagedAgentsSkillNotFoundDeploymentPausedReasonErrorObject object`

    A skill referenced by the deployment's agent no longer exists.

    - `type: "skill_not_found_error"`

  - `BetaManagedAgentsVaultArchivedDeploymentPausedReasonErrorObject object`

    A vault referenced by the deployment is archived.

    - `type: "vault_archived_error"`

  - `BetaManagedAgentsUnknownDeploymentPausedReasonErrorObject object`

    An unrecognized error auto-paused the deployment. A fallback variant; matches a run whose `error.type` is `unknown_error`.

    - `type: "unknown_error"`

  - `BetaManagedAgentsSelfHostedResourcesUnsupportedDeploymentPausedReasonErrorObject object`

    The deployment configures resources, but its environment is self-hosted and cannot mount them.

    - `type: "self_hosted_resources_unsupported_error"`

  - `BetaManagedAgentsMCPEgressBlockedDeploymentPausedReasonErrorObject object`

    An MCP server host used by the deployment's agent is blocked by the environment's network policy.

    - `type: "mcp_egress_blocked_error"`

### Beta Managed Agents Deployment Status

- `BetaManagedAgentsDeploymentStatus = "active" or "paused"`

  Lifecycle status of a deployment.

  - `"active"`

    The deployment is active and can run sessions. Archived deployments also report this status; check `archived_at` to distinguish them.

  - `"paused"`

    The deployment is paused. Autonomous triggers are suppressed; manual runs are still permitted.

### Beta Managed Agents Deployment System Message Event

- `BetaManagedAgentsDeploymentSystemMessageEvent object`

  Privileged context for the accompanying turn and all subsequent turns, appended to the session's system context as a `role: "system"` turn rather than replacing the top-level system prompt.

  - `type: "system.message"`

  - `content: array of BetaManagedAgentsSystemContentBlock`

    System content blocks to append. Text-only.

    - `type: "text"`

    - `text: string`

      The text content.

      minLength: 1

### Beta Managed Agents Deployment User Define Outcome Event

- `BetaManagedAgentsDeploymentUserDefineOutcomeEvent object`

  An outcome the agent should work toward. The agent begins work on receipt.

  - `type: "user.define_outcome"`

  - `description: string`

    What the agent should produce. This is the task specification.

  - `rubric: BetaManagedAgentsFileRubric or BetaManagedAgentsTextRubric`

    How to grade the outcome. Text or file reference.

    - `BetaManagedAgentsFileRubric object`

      Rubric referenced by a file uploaded via the Files API.

      - `type: "file"`

      - `file_id: string`

        ID of the rubric file.

    - `BetaManagedAgentsTextRubric object`

      Rubric content provided inline as text.

      - `type: "text"`

      - `content: string`

        Rubric content. Plain text or markdown — the grader treats it as freeform text.

  - `max_iterations: optional number or null`

    Eval→revision cycles before giving up. Default 3, max 20.

    format: int32

### Beta Managed Agents Deployment User Message Event

- `BetaManagedAgentsDeploymentUserMessageEvent object`

  A user message sent to the session.

  - `type: "user.message"`

  - `content: array of BetaManagedAgentsTextBlock or BetaManagedAgentsImageBlock or BetaManagedAgentsDocumentBlock or BetaManagedAgentsRedactedBlock`

    Array of content blocks for the user message.

    - `BetaManagedAgentsTextBlock object`

      Regular text content.

      - `type: "text"`

      - `text: string`

        The text content.

        minLength: 1

    - `BetaManagedAgentsImageBlock object`

      Image content specified directly as base64 data or as a reference via a URL.

      - `type: "image"`

      - `source: BetaManagedAgentsBase64ImageSource or BetaManagedAgentsURLImageSource or BetaManagedAgentsFileImageSource`

        The source of the image data.

        - `BetaManagedAgentsBase64ImageSource object`

          Base64-encoded image data.

          - `type: "base64"`

          - `data: string`

            Base64-encoded image data.

            minLength: 1

          - `media_type: string`

            MIME type of the image (e.g., "image/png", "image/jpeg", "image/gif", "image/webp").

            minLength: 1

        - `BetaManagedAgentsURLImageSource object`

          Image referenced by URL.

          - `type: "url"`

          - `url: string`

            URL of the image to fetch.

            minLength: 1

        - `BetaManagedAgentsFileImageSource object`

          Image referenced by file ID.

          - `type: "file"`

          - `file_id: string`

            ID of a previously uploaded file.

            minLength: 1

    - `BetaManagedAgentsDocumentBlock object`

      Document content, either specified directly as base64 data, as text, or as a reference via a URL.

      - `type: "document"`

      - `source: BetaManagedAgentsBase64DocumentSource or BetaManagedAgentsPlainTextDocumentSource or BetaManagedAgentsURLDocumentSource or BetaManagedAgentsFileDocumentSource`

        The source of the document data.

        - `BetaManagedAgentsBase64DocumentSource object`

          Base64-encoded document data.

          - `type: "base64"`

          - `data: string`

            Base64-encoded document data.

            minLength: 1

          - `media_type: string`

            MIME type of the document (e.g., "application/pdf").

            minLength: 1

        - `BetaManagedAgentsPlainTextDocumentSource object`

          Plain text document content.

          - `type: "text"`

          - `data: string`

            The plain text content.

            minLength: 1

          - `media_type: "text/plain"`

            MIME type of the text content. Must be "text/plain".

        - `BetaManagedAgentsURLDocumentSource object`

          Document referenced by URL.

          - `type: "url"`

          - `url: string`

            URL of the document to fetch.

            minLength: 1

        - `BetaManagedAgentsFileDocumentSource object`

          Document referenced by file ID.

          - `type: "file"`

          - `file_id: string`

            ID of a previously uploaded file.

            minLength: 1

      - `context: optional string or null`

        Additional context about the document for the model.

      - `title: optional string or null`

        The title of the document.

    - `BetaManagedAgentsRedactedBlock object`

      Placeholder for content withheld by Anthropic model policy.

      - `type: "redacted"`

### Beta Managed Agents Environment Archived Deployment Paused Reason Error Object

- `BetaManagedAgentsEnvironmentArchivedDeploymentPausedReasonErrorObject object`

  The deployment's environment was archived.

  - `type: "environment_archived_error"`

### Beta Managed Agents Environment Not Found Deployment Paused Reason Error Object

- `BetaManagedAgentsEnvironmentNotFoundDeploymentPausedReasonErrorObject object`

  The deployment's environment no longer exists.

  - `type: "environment_not_found_error"`

### Beta Managed Agents Error Deployment Paused Reason

- `BetaManagedAgentsErrorDeploymentPausedReason object`

  A scheduled fire recorded a failed run whose error auto-pauses the deployment.

  - `type: "error"`

  - `error: BetaManagedAgentsDeploymentPausedReasonErrorObject`

    The failed run's error.

    - `BetaManagedAgentsEnvironmentArchivedDeploymentPausedReasonErrorObject object`

      The deployment's environment was archived.

      - `type: "environment_archived_error"`

    - `BetaManagedAgentsAgentArchivedDeploymentPausedReasonErrorObject object`

      The deployment's agent was archived.

      - `type: "agent_archived_error"`

    - `BetaManagedAgentsEnvironmentNotFoundDeploymentPausedReasonErrorObject object`

      The deployment's environment no longer exists.

      - `type: "environment_not_found_error"`

    - `BetaManagedAgentsVaultNotFoundDeploymentPausedReasonErrorObject object`

      A vault referenced by the deployment no longer exists.

      - `type: "vault_not_found_error"`

    - `BetaManagedAgentsFileNotFoundDeploymentPausedReasonErrorObject object`

      A file resource referenced by the deployment no longer exists.

      - `type: "file_not_found_error"`

    - `BetaManagedAgentsSessionResourceNotFoundDeploymentPausedReasonErrorObject object`

      A referenced resource no longer exists and its kind was not reported.

      - `type: "session_resource_not_found_error"`

    - `BetaManagedAgentsWorkspaceArchivedDeploymentPausedReasonErrorObject object`

      The deployment's workspace was archived.

      - `type: "workspace_archived_error"`

    - `BetaManagedAgentsOrganizationDisabledDeploymentPausedReasonErrorObject object`

      The deployment's organization is disabled.

      - `type: "organization_disabled_error"`

    - `BetaManagedAgentsMemoryStoreArchivedDeploymentPausedReasonErrorObject object`

      A memory store referenced by the deployment is archived.

      - `type: "memory_store_archived_error"`

    - `BetaManagedAgentsSkillNotFoundDeploymentPausedReasonErrorObject object`

      A skill referenced by the deployment's agent no longer exists.

      - `type: "skill_not_found_error"`

    - `BetaManagedAgentsVaultArchivedDeploymentPausedReasonErrorObject object`

      A vault referenced by the deployment is archived.

      - `type: "vault_archived_error"`

    - `BetaManagedAgentsUnknownDeploymentPausedReasonErrorObject object`

      An unrecognized error auto-paused the deployment. A fallback variant; matches a run whose `error.type` is `unknown_error`.

      - `type: "unknown_error"`

    - `BetaManagedAgentsSelfHostedResourcesUnsupportedDeploymentPausedReasonErrorObject object`

      The deployment configures resources, but its environment is self-hosted and cannot mount them.

      - `type: "self_hosted_resources_unsupported_error"`

    - `BetaManagedAgentsMCPEgressBlockedDeploymentPausedReasonErrorObject object`

      An MCP server host used by the deployment's agent is blocked by the environment's network policy.

      - `type: "mcp_egress_blocked_error"`

### Beta Managed Agents File Not Found Deployment Paused Reason Error Object

- `BetaManagedAgentsFileNotFoundDeploymentPausedReasonErrorObject object`

  A file resource referenced by the deployment no longer exists.

  - `type: "file_not_found_error"`

### Beta Managed Agents File Resource Config

- `BetaManagedAgentsFileResourceConfig object`

  A file mounted into each session's container.

  - `type: "file"`

  - `file_id: string`

    ID of a previously uploaded file.

  - `mount_path: optional string or null`

    Mount path in the container. Defaults to `/mnt/session/uploads/<file_id>`.

### Beta Managed Agents GitHub Repository Resource Config

- `BetaManagedAgentsGitHubRepositoryResourceConfig object`

  A GitHub repository mounted into each session's container. The authorization token is write-only and never returned.

  - `type: "github_repository"`

  - `url: string`

    Github URL of the repository

  - `checkout: optional BetaManagedAgentsBranchCheckout or BetaManagedAgentsCommitCheckout or null`

    Branch or commit to check out. Defaults to the repository's default branch.

    - `BetaManagedAgentsBranchCheckout object`

      - `type: "branch"`

      - `name: string`

        Branch name to check out.

        minLength: 1, maxLength: 255

    - `BetaManagedAgentsCommitCheckout object`

      - `type: "commit"`

      - `sha: string`

        Full commit SHA to check out.

        minLength: 7, maxLength: 64, pattern: ^[0-9a-fA-F]+$

  - `mount_path: optional string or null`

    Mount path in the container. Defaults to `/workspace/<repo-name>`.

### Beta Managed Agents Manual Deployment Paused Reason

- `BetaManagedAgentsManualDeploymentPausedReason object`

  The caller invoked the pause endpoint on the deployment.

  - `type: "manual"`

### Beta Managed Agents MCP Egress Blocked Deployment Paused Reason Error Object

- `BetaManagedAgentsMCPEgressBlockedDeploymentPausedReasonErrorObject object`

  An MCP server host used by the deployment's agent is blocked by the environment's network policy.

  - `type: "mcp_egress_blocked_error"`

### Beta Managed Agents Memory Store Archived Deployment Paused Reason Error Object

- `BetaManagedAgentsMemoryStoreArchivedDeploymentPausedReasonErrorObject object`

  A memory store referenced by the deployment is archived.

  - `type: "memory_store_archived_error"`

### Beta Managed Agents Memory Store Resource Config

- `BetaManagedAgentsMemoryStoreResourceConfig object`

  A memory store attached to each session created from this deployment.

  - `type: "memory_store"`

  - `memory_store_id: string`

    The memory store ID (memstore_...). Must belong to the caller's organization and workspace.

  - `access: optional "read_write" or "read_only" or null`

    Access mode for the mounted store. Defaults to `read_write`. `read_only` mounts the store as a read-only filesystem.

    - `"read_write"`

    - `"read_only"`

  - `instructions: optional string or null`

    Per-attachment guidance for the agent on how to use this store. Rendered into the memory section of the system prompt. Max 4096 chars.

### Beta Managed Agents Organization Disabled Deployment Paused Reason Error Object

- `BetaManagedAgentsOrganizationDisabledDeploymentPausedReasonErrorObject object`

  The deployment's organization is disabled.

  - `type: "organization_disabled_error"`

### Beta Managed Agents Schedule

- `BetaManagedAgentsSchedule object`

  A recurring schedule with computed runtime timestamps. Discriminated union — only cron is supported currently.

  - `type: "cron"`

  - `expression: string`

    5-field POSIX cron expression: minute hour day-of-month month day-of-week (e.g., "0 9 * * 1-5" for weekdays at 9am). Day-of-week is 0-7 where 0 and 7 both mean Sunday. Extended cron syntax - seconds or year fields, and the special characters L, W, #, and ? - is not supported, nor are predefined shortcuts (@daily).

    minLength: 1, maxLength: 256

  - `timezone: string`

    IANA timezone identifier (e.g., "America/Los_Angeles", "UTC").

    minLength: 1

  - `last_run_at: optional string or null`

    Time the most recent scheduled run actually started. Null until one completes; preserved after the deployment is archived. Manual runs do not update this.

    format: date-time

  - `upcoming_runs_at: optional array of string`

    Up to 5 timestamps of upcoming cron occurrences. Non-empty for active and paused deployments (reflects what the schedule would do if unpaused); empty once the deployment is archived (`archived_at` set). Each fire is offset by a small per-schedule jitter, so a run will actually start at or shortly after its listed time.

### Beta Managed Agents Schedule Params

- `BetaManagedAgentsScheduleParams object`

  A recurring schedule. Discriminated union — only cron is supported currently.

  - `type: "cron"`

  - `expression: string`

    5-field POSIX cron expression: minute hour day-of-month month day-of-week (e.g., "0 9 * * 1-5" for weekdays at 9am). Day-of-week is 0-7 where 0 and 7 both mean Sunday. Extended cron syntax - seconds or year fields, and the special characters L, W, #, and ? - is not supported, nor are predefined shortcuts (@daily).

    minLength: 1, maxLength: 256

  - `timezone: string`

    Required. IANA timezone identifier (e.g., "America/Los_Angeles", "UTC"). Validated against the IANA timezone database.

    minLength: 1

### Beta Managed Agents Self Hosted Resources Unsupported Deployment Paused Reason Error Object

- `BetaManagedAgentsSelfHostedResourcesUnsupportedDeploymentPausedReasonErrorObject object`

  The deployment configures resources, but its environment is self-hosted and cannot mount them.

  - `type: "self_hosted_resources_unsupported_error"`

### Beta Managed Agents Session Resource Config

- `BetaManagedAgentsSessionResourceConfig = BetaManagedAgentsGitHubRepositoryResourceConfig or BetaManagedAgentsFileResourceConfig or BetaManagedAgentsMemoryStoreResourceConfig`

  A configured session resource. Echoes the input minus write-only credentials.

  - `BetaManagedAgentsGitHubRepositoryResourceConfig object`

    A GitHub repository mounted into each session's container. The authorization token is write-only and never returned.

    - `type: "github_repository"`

    - `url: string`

      Github URL of the repository

    - `checkout: optional BetaManagedAgentsBranchCheckout or BetaManagedAgentsCommitCheckout or null`

      Branch or commit to check out. Defaults to the repository's default branch.

      - `BetaManagedAgentsBranchCheckout object`

        - `type: "branch"`

        - `name: string`

          Branch name to check out.

          minLength: 1, maxLength: 255

      - `BetaManagedAgentsCommitCheckout object`

        - `type: "commit"`

        - `sha: string`

          Full commit SHA to check out.

          minLength: 7, maxLength: 64, pattern: ^[0-9a-fA-F]+$

    - `mount_path: optional string or null`

      Mount path in the container. Defaults to `/workspace/<repo-name>`.

  - `BetaManagedAgentsFileResourceConfig object`

    A file mounted into each session's container.

    - `type: "file"`

    - `file_id: string`

      ID of a previously uploaded file.

    - `mount_path: optional string or null`

      Mount path in the container. Defaults to `/mnt/session/uploads/<file_id>`.

  - `BetaManagedAgentsMemoryStoreResourceConfig object`

    A memory store attached to each session created from this deployment.

    - `type: "memory_store"`

    - `memory_store_id: string`

      The memory store ID (memstore_...). Must belong to the caller's organization and workspace.

    - `access: optional "read_write" or "read_only" or null`

      Access mode for the mounted store. Defaults to `read_write`. `read_only` mounts the store as a read-only filesystem.

      - `"read_write"`

      - `"read_only"`

    - `instructions: optional string or null`

      Per-attachment guidance for the agent on how to use this store. Rendered into the memory section of the system prompt. Max 4096 chars.

### Beta Managed Agents Session Resource Not Found Deployment Paused Reason Error Object

- `BetaManagedAgentsSessionResourceNotFoundDeploymentPausedReasonErrorObject object`

  A referenced resource no longer exists and its kind was not reported.

  - `type: "session_resource_not_found_error"`

### Beta Managed Agents Skill Not Found Deployment Paused Reason Error Object

- `BetaManagedAgentsSkillNotFoundDeploymentPausedReasonErrorObject object`

  A skill referenced by the deployment's agent no longer exists.

  - `type: "skill_not_found_error"`

### Beta Managed Agents Unknown Deployment Paused Reason Error Object

- `BetaManagedAgentsUnknownDeploymentPausedReasonErrorObject object`

  An unrecognized error auto-paused the deployment. A fallback variant; matches a run whose `error.type` is `unknown_error`.

  - `type: "unknown_error"`

### Beta Managed Agents Vault Archived Deployment Paused Reason Error Object

- `BetaManagedAgentsVaultArchivedDeploymentPausedReasonErrorObject object`

  A vault referenced by the deployment is archived.

  - `type: "vault_archived_error"`

### Beta Managed Agents Vault Not Found Deployment Paused Reason Error Object

- `BetaManagedAgentsVaultNotFoundDeploymentPausedReasonErrorObject object`

  A vault referenced by the deployment no longer exists.

  - `type: "vault_not_found_error"`

### Beta Managed Agents Workspace Archived Deployment Paused Reason Error Object

- `BetaManagedAgentsWorkspaceArchivedDeploymentPausedReasonErrorObject object`

  The deployment's workspace was archived.

  - `type: "workspace_archived_error"`