---
title: Detach Bundle
url: https://platform.claude.com/docs/en/api/beta/organization/claude_tag/bundles/targets/delete
---

# Detach Bundle

**DELETE** `/v1/organizations/claude_tag/bundles/{bundle_id}/targets/{target_id}`

Detach a Bundle from a Slack channel or a Slack workspace. A repeated detach returns 404.

## Path parameters

- `bundle_id: string`

  The Bundle's identifier, starting with `capp_`.

- `target_id: string`

  The Bundle Target's identifier, starting with `btgt_`. Attach Bundle and List Bundle Targets return it. It is never the identifier of the channel or workspace.

## Headers

- `"anthropic-version": optional string`

  The version of the Claude API you want to use.

  Read more about versioning and our version history [here](https://platform.claude.com/docs/en/api/versioning?sdk=http).

- `"anthropic-beta": optional array of AnthropicBeta`

  This endpoint is in beta: requests must send `experimental-claude-tag-2026-10-21` in this header.

  - `string`

  - `"computer-use-2024-10-22"`

  - `"computer-use-2025-01-24"`

  - `"output-128k-2025-02-19"`

  - `"mcp-client-2025-04-04"`

  - `"mcp-client-2025-11-20"`

  - `"dev-full-thinking-2025-05-14"`

  - `"interleaved-thinking-2025-05-14"`

  - `"code-execution-2025-05-22"`

  - `"context-1m-2025-08-07"`

  - `"context-management-2025-06-27"`

  - `"model-context-window-exceeded-2025-08-26"`

  - `"fast-mode-2026-02-01"`

  - `"output-300k-2026-03-24"`

  - `"user-profiles-2026-03-24"`

  - `"user-profiles-2026-08-18"`

  - `"user-profiles-2026-09-04"`

  - `"advisor-tool-2026-03-01"`

  - `"managed-agents-2026-04-01"`

  - `"dreaming-2026-04-21"`

  - `"thinking-token-count-2026-05-13"`

  - `"server-side-fallback-2026-06-01"`

  - `"server-side-fallback-2026-07-01"`

  - `"fallback-credit-2026-06-01"`

  - `"fallback-credit-2026-07-01"`

  - `"agent-memory-2026-07-22"`

  - `"mid-conversation-tool-changes-2026-07-01"`

  - `"compact-2026-01-12"`

  - `"computer-use-2025-11-24"`

  - `"mcp-tunnels-2026-06-22"`

  - `"structured-outputs-2025-11-13"`

  - `"task-budgets-2026-03-13"`

  - `"thinking-display-updates-2026-08-18"`

  - `"mid-conversation-output-config-2026-07-01"`

  - `"thinking-binding-controls-2026-08-01"`

  - `"mid-conversation-system-clear-at-2026-08-21"`

  - `"compact-2026-09-04"`

  - `"inline-tools-2026-09-15"`

  - `"mcp-client-2026-09-15"`

  - `"ce-plugins-2026-09-01"`

  - `"spend-limit-reads-2026-09-26"`

  - `"telemetry-destinations-2026-08-11"`

  - `"webhooks-2026-10-07"`

  - `"admin-user-sign-out-2026-10-08"`

  - `"message-threads-2026-08-12"`

  - `"analytics-usage-cost-2026-08-24"`

  - `"experimental-claude-tag-2026-10-21"`

  - `"admin-ip-allowlist-2026-10-22"`

  - `"ce-claude-code-managed-settings-2026-10-06"`

  - `"ce-connectors-2026-09-16"`

  - `"ce-project-tags-2026-10-09"`

  - `"efs-2026-10-01"`

  - `"google-managed-data-controls-2026-09-01"`

  - `"mcp-client-2026-11-21"`

  - `"platform-efs-attestation-2026-11-05"`

  - `"resumption-2026-10-08"`

  - `"thinking-display-titles-2026-12-01"`

  - `"user-profiles-billing-2026-10-01"`

## Returns

- `BetaClaudeTagDeletedBundleTarget object`

  Confirms that a Bundle was detached.

  - `type: "bundle_target_deleted"`

  - `bundle_target_id: string`

    The identifier the Bundle Target had.

  - `id: string`

    **Deprecated**: Use `bundle_target_id` instead. It always has the same value as `id`.

    The identifier the Bundle Target had.

## Errors

Any method can also return the general [HTTP errors](https://platform.claude.com/docs/en/api/errors?sdk=http).

Each code below is the value of `error.details.error_code` in the response body.

- `api_key_scope_missing` (HTTP status 403)

  The API key lacks the scope the request needs: `read:claude_tag` for a read, `write:claude_tag` for a change.

- `claude_tag_writes_not_enabled` (HTTP status 403)

  Changes through the Claude Tag API are not enabled for the organization.

- `compliance_configuration_restricted` (HTTP status 403)

  The organization's compliance configuration does not let Claude Tag store anything new.

- `organization_level_scoped_api_key_required` (HTTP status 403)

  The credential is not a scoped API key that is bound at the organization level.

## Example

```bash
curl https://api.anthropic.com/v1/organizations/claude_tag/bundles/$BUNDLE_ID/targets/$TARGET_ID \
    -X DELETE \
    -H 'anthropic-version: 2026-10-21' \
    -H 'anthropic-beta: experimental-claude-tag-2026-10-21' \
    -H "Authorization: Bearer $ANTHROPIC_API_KEY"
```

### Response (200)

```json
{
  "id": "id",
  "bundle_target_id": "bundle_target_id",
  "type": "bundle_target_deleted"
}
```