---
title: Disable API Key
url: https://platform.claude.com/docs/en/api/beta/organization/api_keys/disable
---

# Disable API Key

**POST** `/v1/organizations/api_keys/{api_key_id}/disable`

Turn an API key off until it's enabled again.

Its `status` becomes `inactive`, and requests that use it are refused.

## Path parameters

- `api_key_id: string`

  ID of the API key.

## Headers

- `"anthropic-version": optional string`

  The version of the Claude API you want to use.

  Read more about versioning and our version history [here](https://platform.claude.com/docs/en/api/versioning?sdk=http).

## Returns

- `BetaAPIKey object`

  - `type: "api_key"`

    Object type.

    For API Keys, this is always `"api_key"`.

    default: api_key

  - `id: string`

    ID of the API key.

  - `created_at: string`

    RFC 3339 datetime string indicating when the API Key was created.

    format: date-time

  - `created_by: BetaAPIKeyCreatedBy or null`

    The ID and type of the actor that created the API key, or `null` when the
    creator is not recorded (legacy, workload-identity-federated, or
    system-created keys).

    - `type: "service_account" or "user"`

      Type of the actor that created the object.

      - `"service_account"`

      - `"user"`

    - `id: string`

      ID of the actor that created the object.

  - `expires_at: string or null`

    RFC 3339 datetime string indicating when the API Key expires, or `null` if it never expires.

    format: date-time

  - `key_type: BetaAPIKeyType`

    Type of the API key.

    - `"user"` or `"service_account"`: acts as the user or service account in `principal`.
    - `"legacy_workspace"`: has a Workspace and no `principal`.
    - `"legacy_admin"`: an Admin API key, which has no Workspace and no `principal`.

    No type will ever need more data, because `principal` and `scope` hold it.

    - `"legacy_admin"`

    - `"legacy_workspace"`

    - `"service_account"`

    - `"user"`

  - `name: string`

    Name of the API key.

  - `partial_key_hint: string or null`

    Partially redacted hint for the API key.

  - `principal: BetaAPIKeyUserActor or BetaAPIKeyServiceAccountActor or null`

    The principal the API key acts as (a User or a Service Account), or `null` if the API key is not bound to a principal.

    - `BetaAPIKeyUserActor object`

      - `type: "user_actor"`

        Principal type. Always `"user_actor"` for a User.

        default: user_actor

      - `user_id: string`

        ID of the User the API key acts as.

    - `BetaAPIKeyServiceAccountActor object`

      - `type: "service_account_actor"`

        Principal type. Always `"service_account_actor"` for a Service Account.

        default: service_account_actor

      - `service_account_id: string`

        ID of the Service Account the API key acts as.

  - `scope: BetaAPIKeyOrganizationScope or BetaAPIKeyWorkspaceScope`

    Where the API key belongs: its Workspace (`{"type": "workspace", "workspace_id": "wrkspc_..."}`, with the Workspace's real ID even when it is the organization's default Workspace), or the organization (`{"type": "organization"}`) for an Admin API key or a principal-bound API key that has no Workspace.

    - `BetaAPIKeyOrganizationScope object`

      - `type: "organization"`

        Scope type. Always `"organization"`: the API key has no Workspace. Only a principal-bound API key or an Admin API key can have this scope.

        default: organization

    - `BetaAPIKeyWorkspaceScope object`

      - `type: "workspace"`

        Scope type. Always `"workspace"`: the API key belongs to one Workspace.

        default: workspace

      - `workspace_id: string`

        ID of the Workspace the API key belongs to, including when it is the organization's default Workspace.

  - `status: "active" or "archived" or "expired" or "inactive"`

    Status of the API key.

    - `"active"`

    - `"archived"`

    - `"expired"`

    - `"inactive"`

## Errors

Any method can also return the general [HTTP errors](https://platform.claude.com/docs/en/api/errors?sdk=http).

Each code below is the value of `error.details.error_code` in the response body.

- `api_key_requester_unconfirmed` (HTTP status 403)

  The API could not confirm that this request came from your organization, so it refused a change to an API key. If you were updating an API key, the key did not change. If you were archiving a service account, it is archived, but some of its API keys are not. If you were removing a user, they are still a member, but they may be signed out and some of their API keys may be turned off. It is safe to send the same request again. If the error continues, contact Anthropic support and give them the `request_id` from this response.

- `sandbox_egress_restricted` (HTTP status 403)

  The request came from a Claude sandbox with restricted network access, which is not allowed to make this request. Send it from outside the sandbox, or from a sandbox with unrestricted network access.

## Example

```bash
curl https://api.anthropic.com/v1/organizations/api_keys/$API_KEY_ID/disable \
    -X POST \
    -H 'Content-Length: 0' \
    -H 'anthropic-version: 2026-10-21' \
    -H "Authorization: Bearer $ANTHROPIC_API_KEY"
```

### Response (200)

```json
{
  "id": "apikey_01BcDeFgHjKmNpQrStUvWxYz",
  "created_at": "2024-10-30T23:58:27.427722Z",
  "created_by": {
    "id": "user_01WxYzAbCdEfGhJkMnPqRsTu",
    "type": "user"
  },
  "expires_at": "2024-10-30T23:58:27.427722Z",
  "key_type": "user",
  "name": "Developer Key",
  "partial_key_hint": "sk-ant-api03-R2D...igAA",
  "principal": {
    "type": "user_actor",
    "user_id": "user_01WxYzAbCdEfGhJkMnPqRsTu"
  },
  "scope": {
    "type": "workspace",
    "workspace_id": "wrkspc_01AbCdEfGhJkLmNpQrStUvWx"
  },
  "status": "active",
  "type": "api_key"
}
```