---
title: Domains
url: https://platform.claude.com/docs/en/api/beta/organization/claude_tag/bundles/domains
---

# Domains

## List Bundle Domains

**GET** `/v1/organizations/claude_tag/bundles/{bundle_id}/domains`

List the hosts that a Bundle allows or blocks, newest first by `created_at`.

### Path parameters

- `bundle_id: string`

  The Bundle's identifier, starting with `capp_`.

### Query parameters

- `limit: optional number`

  Number of items to return per page, between 1 and 100. Defaults to 20.

  format: int32, maximum: 100

- `page: optional string`

  Opaque cursor from a previous response's `next_page`.

### Headers

- `"anthropic-version": optional string`

  The version of the Claude API you want to use.

  Read more about versioning and our version history [here](https://platform.claude.com/docs/en/api/versioning?sdk=http).

- `"anthropic-beta": optional array of AnthropicBeta`

  This endpoint is in beta: requests must send `experimental-claude-tag-2026-10-21` in this header.

  - `string`

  - `"computer-use-2024-10-22"`

  - `"computer-use-2025-01-24"`

  - `"output-128k-2025-02-19"`

  - `"mcp-client-2025-04-04"`

  - `"mcp-client-2025-11-20"`

  - `"dev-full-thinking-2025-05-14"`

  - `"interleaved-thinking-2025-05-14"`

  - `"code-execution-2025-05-22"`

  - `"context-1m-2025-08-07"`

  - `"context-management-2025-06-27"`

  - `"model-context-window-exceeded-2025-08-26"`

  - `"fast-mode-2026-02-01"`

  - `"output-300k-2026-03-24"`

  - `"user-profiles-2026-03-24"`

  - `"user-profiles-2026-08-18"`

  - `"user-profiles-2026-09-04"`

  - `"advisor-tool-2026-03-01"`

  - `"managed-agents-2026-04-01"`

  - `"dreaming-2026-04-21"`

  - `"thinking-token-count-2026-05-13"`

  - `"server-side-fallback-2026-06-01"`

  - `"server-side-fallback-2026-07-01"`

  - `"fallback-credit-2026-06-01"`

  - `"fallback-credit-2026-07-01"`

  - `"agent-memory-2026-07-22"`

  - `"mid-conversation-tool-changes-2026-07-01"`

  - `"compact-2026-01-12"`

  - `"computer-use-2025-11-24"`

  - `"mcp-tunnels-2026-06-22"`

  - `"structured-outputs-2025-11-13"`

  - `"task-budgets-2026-03-13"`

  - `"thinking-display-updates-2026-08-18"`

  - `"mid-conversation-output-config-2026-07-01"`

  - `"thinking-binding-controls-2026-08-01"`

  - `"mid-conversation-system-clear-at-2026-08-21"`

  - `"compact-2026-09-04"`

  - `"inline-tools-2026-09-15"`

  - `"mcp-client-2026-09-15"`

  - `"ce-plugins-2026-09-01"`

  - `"spend-limit-reads-2026-09-26"`

  - `"telemetry-destinations-2026-08-11"`

  - `"webhooks-2026-10-07"`

  - `"admin-user-sign-out-2026-10-08"`

  - `"message-threads-2026-08-12"`

  - `"analytics-usage-cost-2026-08-24"`

  - `"experimental-claude-tag-2026-10-21"`

  - `"admin-ip-allowlist-2026-10-22"`

  - `"ce-claude-code-managed-settings-2026-10-06"`

  - `"ce-connectors-2026-09-16"`

  - `"ce-project-tags-2026-10-09"`

  - `"efs-2026-10-01"`

  - `"google-managed-data-controls-2026-09-01"`

  - `"mcp-client-2026-11-21"`

  - `"platform-efs-attestation-2026-11-05"`

  - `"resumption-2026-10-08"`

  - `"thinking-display-titles-2026-12-01"`

  - `"user-profiles-billing-2026-10-01"`

### Returns

- `data: array of BetaClaudeTagBundleDomain`

  Bundle Domains on this page, newest first.

  - `type: "bundle_domain"`

  - `id: string`

    The Bundle Domain's identifier. Starts with `apr_`.

  - `action: BetaClaudeTagBundleDomainAction`

    What happens to those requests.

    - `BetaClaudeTagBundleDomainAllow object`

      Let the requests through.

      - `type: "allow"`

    - `BetaClaudeTagBundleDomainBlock object`

      Refuse the requests.

      - `type: "block"`

  - `bundle_id: string`

    The Bundle's identifier. Starts with `capp_`.

  - `created_at: string`

    Time the Bundle Domain was created.

    format: date-time

  - `match: BetaClaudeTagBundleDomainMatch`

    The requests it covers.

    - `condition: string or null`

      A CEL expression that the requests also fit. Null when there is none. This API cannot set it.

    - `hosts: array of string`

      The hosts. An entry is a hostname, or `*.` followed by a domain, which covers the hosts under that domain and not the domain itself. `["*"]` covers every host. Never empty.

    - `methods: array of BetaClaudeTagBundleDomainMethod or null`

      The HTTP methods. Null for every method.

      - `"GET"`

      - `"HEAD"`

      - `"POST"`

      - `"PUT"`

      - `"PATCH"`

      - `"DELETE"`

      - `"OPTIONS"`

    - `path_patterns: array of string or null`

      RE2 regular expressions for the paths. Null for every path.

    - `ports: array of number or null`

      The ports. Null for every port.

  - `read_only: boolean`

    True when this API cannot update or delete the Bundle Domain.

  - `updated_at: string`

    Time of the last change to the Bundle Domain.

    format: date-time

- `next_page: string or null`

  Cursor for the next page. Null on the last page.

### Errors

Any method can also return the general [HTTP errors](https://platform.claude.com/docs/en/api/errors?sdk=http).

Each code below is the value of `error.details.error_code` in the response body.

- `api_key_scope_missing` (HTTP status 403)

  The API key lacks the scope the request needs: `read:claude_tag` for a read, `write:claude_tag` for a change.

- `claude_tag_writes_not_enabled` (HTTP status 403)

  Changes through the Claude Tag API are not enabled for the organization.

- `compliance_configuration_restricted` (HTTP status 403)

  The organization's compliance configuration does not let Claude Tag store anything new.

- `organization_level_scoped_api_key_required` (HTTP status 403)

  The credential is not a scoped API key that is bound at the organization level.

### Example

```bash
curl https://api.anthropic.com/v1/organizations/claude_tag/bundles/$BUNDLE_ID/domains \
    -H 'anthropic-version: 2026-10-21' \
    -H 'anthropic-beta: experimental-claude-tag-2026-10-21' \
    -H "Authorization: Bearer $ANTHROPIC_API_KEY"
```

#### Response (200)

```json
{
  "data": [
    {
      "id": "apr_01SvpyRQK3nN6eH9uhRA7n1q",
      "action": {
        "type": "allow"
      },
      "bundle_id": "capp_011CZkZjLP1cWxj5EtMmdgbq",
      "created_at": "2026-12-01T17:00:00Z",
      "match": {
        "condition": null,
        "hosts": [
          "example.com"
        ],
        "methods": [
          "GET",
          "HEAD",
          "OPTIONS"
        ],
        "path_patterns": [
          "^/docs(/|$)"
        ],
        "ports": [
          443
        ]
      },
      "read_only": false,
      "type": "bundle_domain",
      "updated_at": "2026-12-01T17:00:00Z"
    }
  ],
  "next_page": "next_page"
}
```

## Create Bundle Domain

**POST** `/v1/organizations/claude_tag/bundles/{bundle_id}/domains`

Allow or block requests in the sessions that can use a Bundle. In an Anthropic-hosted environment, this does not apply to Claude's fetch tool or to API requests and Git operations on GitHub. A Bundle attached closer to the channel can override a block. Allowing a named host covers only `GET`, `HEAD`, and `OPTIONS` by default and stops other methods that only the environment allowed. The request can be sent again after a timeout or a 5xx: it returns 409 if the Bundle Domain was stored.

### Path parameters

- `bundle_id: string`

  The Bundle's identifier, starting with `capp_`.

### Headers

- `"anthropic-version": optional string`

  The version of the Claude API you want to use.

  Read more about versioning and our version history [here](https://platform.claude.com/docs/en/api/versioning?sdk=http).

- `"anthropic-beta": optional array of AnthropicBeta`

  This endpoint is in beta: requests must send `experimental-claude-tag-2026-10-21` in this header.

  - `string`

  - `"computer-use-2024-10-22"`

  - `"computer-use-2025-01-24"`

  - `"output-128k-2025-02-19"`

  - `"mcp-client-2025-04-04"`

  - `"mcp-client-2025-11-20"`

  - `"dev-full-thinking-2025-05-14"`

  - `"interleaved-thinking-2025-05-14"`

  - `"code-execution-2025-05-22"`

  - `"context-1m-2025-08-07"`

  - `"context-management-2025-06-27"`

  - `"model-context-window-exceeded-2025-08-26"`

  - `"fast-mode-2026-02-01"`

  - `"output-300k-2026-03-24"`

  - `"user-profiles-2026-03-24"`

  - `"user-profiles-2026-08-18"`

  - `"user-profiles-2026-09-04"`

  - `"advisor-tool-2026-03-01"`

  - `"managed-agents-2026-04-01"`

  - `"dreaming-2026-04-21"`

  - `"thinking-token-count-2026-05-13"`

  - `"server-side-fallback-2026-06-01"`

  - `"server-side-fallback-2026-07-01"`

  - `"fallback-credit-2026-06-01"`

  - `"fallback-credit-2026-07-01"`

  - `"agent-memory-2026-07-22"`

  - `"mid-conversation-tool-changes-2026-07-01"`

  - `"compact-2026-01-12"`

  - `"computer-use-2025-11-24"`

  - `"mcp-tunnels-2026-06-22"`

  - `"structured-outputs-2025-11-13"`

  - `"task-budgets-2026-03-13"`

  - `"thinking-display-updates-2026-08-18"`

  - `"mid-conversation-output-config-2026-07-01"`

  - `"thinking-binding-controls-2026-08-01"`

  - `"mid-conversation-system-clear-at-2026-08-21"`

  - `"compact-2026-09-04"`

  - `"inline-tools-2026-09-15"`

  - `"mcp-client-2026-09-15"`

  - `"ce-plugins-2026-09-01"`

  - `"spend-limit-reads-2026-09-26"`

  - `"telemetry-destinations-2026-08-11"`

  - `"webhooks-2026-10-07"`

  - `"admin-user-sign-out-2026-10-08"`

  - `"message-threads-2026-08-12"`

  - `"analytics-usage-cost-2026-08-24"`

  - `"experimental-claude-tag-2026-10-21"`

  - `"admin-ip-allowlist-2026-10-22"`

  - `"ce-claude-code-managed-settings-2026-10-06"`

  - `"ce-connectors-2026-09-16"`

  - `"ce-project-tags-2026-10-09"`

  - `"efs-2026-10-01"`

  - `"google-managed-data-controls-2026-09-01"`

  - `"mcp-client-2026-11-21"`

  - `"platform-efs-attestation-2026-11-05"`

  - `"resumption-2026-10-08"`

  - `"thinking-display-titles-2026-12-01"`

  - `"user-profiles-billing-2026-10-01"`

### Body parameters

- `action: BetaClaudeTagBundleDomainAction`

  What happens to those requests.

  - `BetaClaudeTagBundleDomainAllow object`

    Let the requests through.

    - `type: "allow"`

  - `BetaClaudeTagBundleDomainBlock object`

    Refuse the requests.

    - `type: "block"`

- `match: BetaClaudeTagBundleDomainMatchParam`

  The requests to cover.

  - `hosts: array of string`

    The hosts. An entry is a hostname, or `*.` followed by a domain. `*.example.com` does not cover `example.com` itself. To allow every host, send `["*"]`. You cannot use `*` in a block or with other hosts.

  - `methods: optional array of BetaClaudeTagBundleDomainMethod or null`

    The HTTP methods. Null covers every method, including `POST` and `DELETE`. Defaults to `GET`, `HEAD`, and `OPTIONS` for an allow and to every method for a block.

    - `"GET"`

    - `"HEAD"`

    - `"POST"`

    - `"PUT"`

    - `"PATCH"`

    - `"DELETE"`

    - `"OPTIONS"`

  - `path_patterns: optional array of string or null`

    RE2 regular expressions for the paths. A pattern can match anywhere in the path. Null, the default, covers every path.

  - `ports: optional array of number or null`

    The port numbers. Defaults to `[443]` for an allow, and to null, which covers every port, for a block. It cannot be null for an allow.

### Returns

- `BetaClaudeTagBundleDomain object`

  A network rule of a Bundle. It allows or blocks requests in the sessions that can use the Bundle.

  - `type: "bundle_domain"`

  - `id: string`

    The Bundle Domain's identifier. Starts with `apr_`.

  - `action: BetaClaudeTagBundleDomainAction`

    What happens to those requests.

    - `BetaClaudeTagBundleDomainAllow object`

      Let the requests through.

      - `type: "allow"`

    - `BetaClaudeTagBundleDomainBlock object`

      Refuse the requests.

      - `type: "block"`

  - `bundle_id: string`

    The Bundle's identifier. Starts with `capp_`.

  - `created_at: string`

    Time the Bundle Domain was created.

    format: date-time

  - `match: BetaClaudeTagBundleDomainMatch`

    The requests it covers.

    - `condition: string or null`

      A CEL expression that the requests also fit. Null when there is none. This API cannot set it.

    - `hosts: array of string`

      The hosts. An entry is a hostname, or `*.` followed by a domain, which covers the hosts under that domain and not the domain itself. `["*"]` covers every host. Never empty.

    - `methods: array of BetaClaudeTagBundleDomainMethod or null`

      The HTTP methods. Null for every method.

      - `"GET"`

      - `"HEAD"`

      - `"POST"`

      - `"PUT"`

      - `"PATCH"`

      - `"DELETE"`

      - `"OPTIONS"`

    - `path_patterns: array of string or null`

      RE2 regular expressions for the paths. Null for every path.

    - `ports: array of number or null`

      The ports. Null for every port.

  - `read_only: boolean`

    True when this API cannot update or delete the Bundle Domain.

  - `updated_at: string`

    Time of the last change to the Bundle Domain.

    format: date-time

### Errors

Any method can also return the general [HTTP errors](https://platform.claude.com/docs/en/api/errors?sdk=http).

Each code below is the value of `error.details.error_code` in the response body.

- `bundle_attachment_not_supported` (HTTP status 400)

  The Bundle has an attachment this API does not support editing, so the Bundle can be changed only in claude.ai.

- `bundle_on_call` (HTTP status 400)

  This Bundle is managed in claude.ai and can't be changed through the API.

- `cmek_not_ruled_out` (HTTP status 400)

  The request is not supported for an organization that may use customer-managed encryption keys.

- `cmek_operation_unsupported` (HTTP status 400)

  The request is not supported for an organization that uses customer-managed encryption keys.

- `credential_host_restricted` (HTTP status 400)

  The organization has a network rule that blocks requests to a host in the request or requires approval for them.

- `domain_limit_exceeded` (HTTP status 400)

  The Bundle holds as many Bundle Domains as it can. Only a create returns this.

- `api_key_scope_missing` (HTTP status 403)

  The API key lacks the scope the request needs: `read:claude_tag` for a read, `write:claude_tag` for a change.

- `claude_tag_writes_not_enabled` (HTTP status 403)

  Changes through the Claude Tag API are not enabled for the organization.

- `compliance_configuration_restricted` (HTTP status 403)

  The organization's compliance configuration does not let Claude Tag store anything new.

- `organization_level_scoped_api_key_required` (HTTP status 403)

  The credential is not a scoped API key that is bound at the organization level.

- `remote_sessions_not_enabled` (HTTP status 403)

  Remote sessions are not enabled for the organization.

- `domain_already_exists` (HTTP status 409)

  Another Bundle Domain of the Bundle has the same `match` and `action`.

### Example

```bash
curl https://api.anthropic.com/v1/organizations/claude_tag/bundles/$BUNDLE_ID/domains \
    -H 'Content-Type: application/json' \
    -H 'anthropic-version: 2026-10-21' \
    -H 'anthropic-beta: experimental-claude-tag-2026-10-21' \
    -H "Authorization: Bearer $ANTHROPIC_API_KEY" \
    -d '{
          "action": {
            "type": "allow"
          },
          "match": {
            "hosts": [
              "example.com"
            ]
          }
        }'
```

#### Response (200)

```json
{
  "id": "apr_01SvpyRQK3nN6eH9uhRA7n1q",
  "action": {
    "type": "allow"
  },
  "bundle_id": "capp_011CZkZjLP1cWxj5EtMmdgbq",
  "created_at": "2026-12-01T17:00:00Z",
  "match": {
    "condition": null,
    "hosts": [
      "example.com"
    ],
    "methods": [
      "GET",
      "HEAD",
      "OPTIONS"
    ],
    "path_patterns": [
      "^/docs(/|$)"
    ],
    "ports": [
      443
    ]
  },
  "read_only": false,
  "type": "bundle_domain",
  "updated_at": "2026-12-01T17:00:00Z"
}
```

## Get Bundle Domain

**GET** `/v1/organizations/claude_tag/bundles/{bundle_id}/domains/{domain_id}`

Get one Bundle Domain.

### Path parameters

- `bundle_id: string`

  The Bundle's identifier, starting with `capp_`.

- `domain_id: string`

  The Bundle Domain's identifier, starting with `apr_`.

### Headers

- `"anthropic-version": optional string`

  The version of the Claude API you want to use.

  Read more about versioning and our version history [here](https://platform.claude.com/docs/en/api/versioning?sdk=http).

- `"anthropic-beta": optional array of AnthropicBeta`

  This endpoint is in beta: requests must send `experimental-claude-tag-2026-10-21` in this header.

  - `string`

  - `"computer-use-2024-10-22"`

  - `"computer-use-2025-01-24"`

  - `"output-128k-2025-02-19"`

  - `"mcp-client-2025-04-04"`

  - `"mcp-client-2025-11-20"`

  - `"dev-full-thinking-2025-05-14"`

  - `"interleaved-thinking-2025-05-14"`

  - `"code-execution-2025-05-22"`

  - `"context-1m-2025-08-07"`

  - `"context-management-2025-06-27"`

  - `"model-context-window-exceeded-2025-08-26"`

  - `"fast-mode-2026-02-01"`

  - `"output-300k-2026-03-24"`

  - `"user-profiles-2026-03-24"`

  - `"user-profiles-2026-08-18"`

  - `"user-profiles-2026-09-04"`

  - `"advisor-tool-2026-03-01"`

  - `"managed-agents-2026-04-01"`

  - `"dreaming-2026-04-21"`

  - `"thinking-token-count-2026-05-13"`

  - `"server-side-fallback-2026-06-01"`

  - `"server-side-fallback-2026-07-01"`

  - `"fallback-credit-2026-06-01"`

  - `"fallback-credit-2026-07-01"`

  - `"agent-memory-2026-07-22"`

  - `"mid-conversation-tool-changes-2026-07-01"`

  - `"compact-2026-01-12"`

  - `"computer-use-2025-11-24"`

  - `"mcp-tunnels-2026-06-22"`

  - `"structured-outputs-2025-11-13"`

  - `"task-budgets-2026-03-13"`

  - `"thinking-display-updates-2026-08-18"`

  - `"mid-conversation-output-config-2026-07-01"`

  - `"thinking-binding-controls-2026-08-01"`

  - `"mid-conversation-system-clear-at-2026-08-21"`

  - `"compact-2026-09-04"`

  - `"inline-tools-2026-09-15"`

  - `"mcp-client-2026-09-15"`

  - `"ce-plugins-2026-09-01"`

  - `"spend-limit-reads-2026-09-26"`

  - `"telemetry-destinations-2026-08-11"`

  - `"webhooks-2026-10-07"`

  - `"admin-user-sign-out-2026-10-08"`

  - `"message-threads-2026-08-12"`

  - `"analytics-usage-cost-2026-08-24"`

  - `"experimental-claude-tag-2026-10-21"`

  - `"admin-ip-allowlist-2026-10-22"`

  - `"ce-claude-code-managed-settings-2026-10-06"`

  - `"ce-connectors-2026-09-16"`

  - `"ce-project-tags-2026-10-09"`

  - `"efs-2026-10-01"`

  - `"google-managed-data-controls-2026-09-01"`

  - `"mcp-client-2026-11-21"`

  - `"platform-efs-attestation-2026-11-05"`

  - `"resumption-2026-10-08"`

  - `"thinking-display-titles-2026-12-01"`

  - `"user-profiles-billing-2026-10-01"`

### Returns

- `BetaClaudeTagBundleDomain object`

  A network rule of a Bundle. It allows or blocks requests in the sessions that can use the Bundle.

  - `type: "bundle_domain"`

  - `id: string`

    The Bundle Domain's identifier. Starts with `apr_`.

  - `action: BetaClaudeTagBundleDomainAction`

    What happens to those requests.

    - `BetaClaudeTagBundleDomainAllow object`

      Let the requests through.

      - `type: "allow"`

    - `BetaClaudeTagBundleDomainBlock object`

      Refuse the requests.

      - `type: "block"`

  - `bundle_id: string`

    The Bundle's identifier. Starts with `capp_`.

  - `created_at: string`

    Time the Bundle Domain was created.

    format: date-time

  - `match: BetaClaudeTagBundleDomainMatch`

    The requests it covers.

    - `condition: string or null`

      A CEL expression that the requests also fit. Null when there is none. This API cannot set it.

    - `hosts: array of string`

      The hosts. An entry is a hostname, or `*.` followed by a domain, which covers the hosts under that domain and not the domain itself. `["*"]` covers every host. Never empty.

    - `methods: array of BetaClaudeTagBundleDomainMethod or null`

      The HTTP methods. Null for every method.

      - `"GET"`

      - `"HEAD"`

      - `"POST"`

      - `"PUT"`

      - `"PATCH"`

      - `"DELETE"`

      - `"OPTIONS"`

    - `path_patterns: array of string or null`

      RE2 regular expressions for the paths. Null for every path.

    - `ports: array of number or null`

      The ports. Null for every port.

  - `read_only: boolean`

    True when this API cannot update or delete the Bundle Domain.

  - `updated_at: string`

    Time of the last change to the Bundle Domain.

    format: date-time

### Errors

Any method can also return the general [HTTP errors](https://platform.claude.com/docs/en/api/errors?sdk=http).

Each code below is the value of `error.details.error_code` in the response body.

- `api_key_scope_missing` (HTTP status 403)

  The API key lacks the scope the request needs: `read:claude_tag` for a read, `write:claude_tag` for a change.

- `claude_tag_writes_not_enabled` (HTTP status 403)

  Changes through the Claude Tag API are not enabled for the organization.

- `compliance_configuration_restricted` (HTTP status 403)

  The organization's compliance configuration does not let Claude Tag store anything new.

- `organization_level_scoped_api_key_required` (HTTP status 403)

  The credential is not a scoped API key that is bound at the organization level.

### Example

```bash
curl https://api.anthropic.com/v1/organizations/claude_tag/bundles/$BUNDLE_ID/domains/$DOMAIN_ID \
    -H 'anthropic-version: 2026-10-21' \
    -H 'anthropic-beta: experimental-claude-tag-2026-10-21' \
    -H "Authorization: Bearer $ANTHROPIC_API_KEY"
```

#### Response (200)

```json
{
  "id": "apr_01SvpyRQK3nN6eH9uhRA7n1q",
  "action": {
    "type": "allow"
  },
  "bundle_id": "capp_011CZkZjLP1cWxj5EtMmdgbq",
  "created_at": "2026-12-01T17:00:00Z",
  "match": {
    "condition": null,
    "hosts": [
      "example.com"
    ],
    "methods": [
      "GET",
      "HEAD",
      "OPTIONS"
    ],
    "path_patterns": [
      "^/docs(/|$)"
    ],
    "ports": [
      443
    ]
  },
  "read_only": false,
  "type": "bundle_domain",
  "updated_at": "2026-12-01T17:00:00Z"
}
```

## Update Bundle Domain

**POST** `/v1/organizations/claude_tag/bundles/{bundle_id}/domains/{domain_id}`

Change a Bundle Domain. It keeps its identifier. A field left out is unchanged, also inside `match`. A change of `action` must also send `ports`, `methods`, and `path_patterns`.

### Path parameters

- `bundle_id: string`

  The Bundle's identifier, starting with `capp_`.

- `domain_id: string`

  The Bundle Domain's identifier, starting with `apr_`.

### Headers

- `"anthropic-version": optional string`

  The version of the Claude API you want to use.

  Read more about versioning and our version history [here](https://platform.claude.com/docs/en/api/versioning?sdk=http).

- `"anthropic-beta": optional array of AnthropicBeta`

  This endpoint is in beta: requests must send `experimental-claude-tag-2026-10-21` in this header.

  - `string`

  - `"computer-use-2024-10-22"`

  - `"computer-use-2025-01-24"`

  - `"output-128k-2025-02-19"`

  - `"mcp-client-2025-04-04"`

  - `"mcp-client-2025-11-20"`

  - `"dev-full-thinking-2025-05-14"`

  - `"interleaved-thinking-2025-05-14"`

  - `"code-execution-2025-05-22"`

  - `"context-1m-2025-08-07"`

  - `"context-management-2025-06-27"`

  - `"model-context-window-exceeded-2025-08-26"`

  - `"fast-mode-2026-02-01"`

  - `"output-300k-2026-03-24"`

  - `"user-profiles-2026-03-24"`

  - `"user-profiles-2026-08-18"`

  - `"user-profiles-2026-09-04"`

  - `"advisor-tool-2026-03-01"`

  - `"managed-agents-2026-04-01"`

  - `"dreaming-2026-04-21"`

  - `"thinking-token-count-2026-05-13"`

  - `"server-side-fallback-2026-06-01"`

  - `"server-side-fallback-2026-07-01"`

  - `"fallback-credit-2026-06-01"`

  - `"fallback-credit-2026-07-01"`

  - `"agent-memory-2026-07-22"`

  - `"mid-conversation-tool-changes-2026-07-01"`

  - `"compact-2026-01-12"`

  - `"computer-use-2025-11-24"`

  - `"mcp-tunnels-2026-06-22"`

  - `"structured-outputs-2025-11-13"`

  - `"task-budgets-2026-03-13"`

  - `"thinking-display-updates-2026-08-18"`

  - `"mid-conversation-output-config-2026-07-01"`

  - `"thinking-binding-controls-2026-08-01"`

  - `"mid-conversation-system-clear-at-2026-08-21"`

  - `"compact-2026-09-04"`

  - `"inline-tools-2026-09-15"`

  - `"mcp-client-2026-09-15"`

  - `"ce-plugins-2026-09-01"`

  - `"spend-limit-reads-2026-09-26"`

  - `"telemetry-destinations-2026-08-11"`

  - `"webhooks-2026-10-07"`

  - `"admin-user-sign-out-2026-10-08"`

  - `"message-threads-2026-08-12"`

  - `"analytics-usage-cost-2026-08-24"`

  - `"experimental-claude-tag-2026-10-21"`

  - `"admin-ip-allowlist-2026-10-22"`

  - `"ce-claude-code-managed-settings-2026-10-06"`

  - `"ce-connectors-2026-09-16"`

  - `"ce-project-tags-2026-10-09"`

  - `"efs-2026-10-01"`

  - `"google-managed-data-controls-2026-09-01"`

  - `"mcp-client-2026-11-21"`

  - `"platform-efs-attestation-2026-11-05"`

  - `"resumption-2026-10-08"`

  - `"thinking-display-titles-2026-12-01"`

  - `"user-profiles-billing-2026-10-01"`

### Body parameters

- `action: optional BetaClaudeTagBundleDomainAction`

  What happens to those requests.

  - `BetaClaudeTagBundleDomainAllow object`

    Let the requests through.

    - `type: "allow"`

  - `BetaClaudeTagBundleDomainBlock object`

    Refuse the requests.

    - `type: "block"`

- `match: optional BetaClaudeTagBundleDomainMatchUpdate`

  The requests to cover.

  - `hosts: optional array of string`

    The hosts, as the whole list. An entry is a hostname, or `*.` followed by a domain. `*.example.com` does not cover `example.com` itself. To allow every host, send `["*"]`. You cannot use `*` in a block or with other hosts.

  - `methods: optional array of BetaClaudeTagBundleDomainMethod or null`

    The HTTP methods, as the whole list. Null covers every method, including `POST` and `DELETE`.

    - `"GET"`

    - `"HEAD"`

    - `"POST"`

    - `"PUT"`

    - `"PATCH"`

    - `"DELETE"`

    - `"OPTIONS"`

  - `path_patterns: optional array of string or null`

    RE2 regular expressions for the paths, as the whole list. A pattern can match anywhere in the path. Null covers every path.

  - `ports: optional array of number or null`

    The port numbers, as the whole list. Null covers every port. It cannot be null for an allow.

### Returns

- `BetaClaudeTagBundleDomain object`

  A network rule of a Bundle. It allows or blocks requests in the sessions that can use the Bundle.

  - `type: "bundle_domain"`

  - `id: string`

    The Bundle Domain's identifier. Starts with `apr_`.

  - `action: BetaClaudeTagBundleDomainAction`

    What happens to those requests.

    - `BetaClaudeTagBundleDomainAllow object`

      Let the requests through.

      - `type: "allow"`

    - `BetaClaudeTagBundleDomainBlock object`

      Refuse the requests.

      - `type: "block"`

  - `bundle_id: string`

    The Bundle's identifier. Starts with `capp_`.

  - `created_at: string`

    Time the Bundle Domain was created.

    format: date-time

  - `match: BetaClaudeTagBundleDomainMatch`

    The requests it covers.

    - `condition: string or null`

      A CEL expression that the requests also fit. Null when there is none. This API cannot set it.

    - `hosts: array of string`

      The hosts. An entry is a hostname, or `*.` followed by a domain, which covers the hosts under that domain and not the domain itself. `["*"]` covers every host. Never empty.

    - `methods: array of BetaClaudeTagBundleDomainMethod or null`

      The HTTP methods. Null for every method.

      - `"GET"`

      - `"HEAD"`

      - `"POST"`

      - `"PUT"`

      - `"PATCH"`

      - `"DELETE"`

      - `"OPTIONS"`

    - `path_patterns: array of string or null`

      RE2 regular expressions for the paths. Null for every path.

    - `ports: array of number or null`

      The ports. Null for every port.

  - `read_only: boolean`

    True when this API cannot update or delete the Bundle Domain.

  - `updated_at: string`

    Time of the last change to the Bundle Domain.

    format: date-time

### Errors

Any method can also return the general [HTTP errors](https://platform.claude.com/docs/en/api/errors?sdk=http).

Each code below is the value of `error.details.error_code` in the response body.

- `bundle_attachment_not_supported` (HTTP status 400)

  The Bundle has an attachment this API does not support editing, so the Bundle can be changed only in claude.ai.

- `bundle_on_call` (HTTP status 400)

  This Bundle is managed in claude.ai and can't be changed through the API.

- `cmek_not_ruled_out` (HTTP status 400)

  The request is not supported for an organization that may use customer-managed encryption keys.

- `cmek_operation_unsupported` (HTTP status 400)

  The request is not supported for an organization that uses customer-managed encryption keys.

- `credential_host_restricted` (HTTP status 400)

  The organization has a network rule that blocks requests to a host in the request or requires approval for them.

- `domain_limit_exceeded` (HTTP status 400)

  The Bundle holds as many Bundle Domains as it can. Only a create returns this.

- `domain_read_only` (HTTP status 400)

  The Bundle Domain is read-only.

- `api_key_scope_missing` (HTTP status 403)

  The API key lacks the scope the request needs: `read:claude_tag` for a read, `write:claude_tag` for a change.

- `claude_tag_writes_not_enabled` (HTTP status 403)

  Changes through the Claude Tag API are not enabled for the organization.

- `compliance_configuration_restricted` (HTTP status 403)

  The organization's compliance configuration does not let Claude Tag store anything new.

- `organization_level_scoped_api_key_required` (HTTP status 403)

  The credential is not a scoped API key that is bound at the organization level.

- `remote_sessions_not_enabled` (HTTP status 403)

  Remote sessions are not enabled for the organization.

- `domain_already_exists` (HTTP status 409)

  Another Bundle Domain of the Bundle has the same `match` and `action`.

- `slack_channel_set_up_settings_conflict` (HTTP status 409)

  The request set the channel up, and something else then changed the channel or removed it. Nothing of `settings` was stored.

### Example

```bash
curl https://api.anthropic.com/v1/organizations/claude_tag/bundles/$BUNDLE_ID/domains/$DOMAIN_ID \
    -H 'Content-Type: application/json' \
    -H 'anthropic-version: 2026-10-21' \
    -H 'anthropic-beta: experimental-claude-tag-2026-10-21' \
    -H "Authorization: Bearer $ANTHROPIC_API_KEY" \
    -d '{
          "match": {
            "hosts": [
              "example.com",
              "*.example.com"
            ]
          }
        }'
```

#### Response (200)

```json
{
  "id": "apr_01SvpyRQK3nN6eH9uhRA7n1q",
  "action": {
    "type": "allow"
  },
  "bundle_id": "capp_011CZkZjLP1cWxj5EtMmdgbq",
  "created_at": "2026-12-01T17:00:00Z",
  "match": {
    "condition": null,
    "hosts": [
      "example.com"
    ],
    "methods": [
      "GET",
      "HEAD",
      "OPTIONS"
    ],
    "path_patterns": [
      "^/docs(/|$)"
    ],
    "ports": [
      443
    ]
  },
  "read_only": false,
  "type": "bundle_domain",
  "updated_at": "2026-12-01T17:00:00Z"
}
```

## Delete Bundle Domain

**DELETE** `/v1/organizations/claude_tag/bundles/{bundle_id}/domains/{domain_id}`

Delete a Bundle Domain. Requests that it allowed or blocked are then decided by what else covers them.

### Path parameters

- `bundle_id: string`

  The Bundle's identifier, starting with `capp_`.

- `domain_id: string`

  The Bundle Domain's identifier, starting with `apr_`.

### Headers

- `"anthropic-version": optional string`

  The version of the Claude API you want to use.

  Read more about versioning and our version history [here](https://platform.claude.com/docs/en/api/versioning?sdk=http).

- `"anthropic-beta": optional array of AnthropicBeta`

  This endpoint is in beta: requests must send `experimental-claude-tag-2026-10-21` in this header.

  - `string`

  - `"computer-use-2024-10-22"`

  - `"computer-use-2025-01-24"`

  - `"output-128k-2025-02-19"`

  - `"mcp-client-2025-04-04"`

  - `"mcp-client-2025-11-20"`

  - `"dev-full-thinking-2025-05-14"`

  - `"interleaved-thinking-2025-05-14"`

  - `"code-execution-2025-05-22"`

  - `"context-1m-2025-08-07"`

  - `"context-management-2025-06-27"`

  - `"model-context-window-exceeded-2025-08-26"`

  - `"fast-mode-2026-02-01"`

  - `"output-300k-2026-03-24"`

  - `"user-profiles-2026-03-24"`

  - `"user-profiles-2026-08-18"`

  - `"user-profiles-2026-09-04"`

  - `"advisor-tool-2026-03-01"`

  - `"managed-agents-2026-04-01"`

  - `"dreaming-2026-04-21"`

  - `"thinking-token-count-2026-05-13"`

  - `"server-side-fallback-2026-06-01"`

  - `"server-side-fallback-2026-07-01"`

  - `"fallback-credit-2026-06-01"`

  - `"fallback-credit-2026-07-01"`

  - `"agent-memory-2026-07-22"`

  - `"mid-conversation-tool-changes-2026-07-01"`

  - `"compact-2026-01-12"`

  - `"computer-use-2025-11-24"`

  - `"mcp-tunnels-2026-06-22"`

  - `"structured-outputs-2025-11-13"`

  - `"task-budgets-2026-03-13"`

  - `"thinking-display-updates-2026-08-18"`

  - `"mid-conversation-output-config-2026-07-01"`

  - `"thinking-binding-controls-2026-08-01"`

  - `"mid-conversation-system-clear-at-2026-08-21"`

  - `"compact-2026-09-04"`

  - `"inline-tools-2026-09-15"`

  - `"mcp-client-2026-09-15"`

  - `"ce-plugins-2026-09-01"`

  - `"spend-limit-reads-2026-09-26"`

  - `"telemetry-destinations-2026-08-11"`

  - `"webhooks-2026-10-07"`

  - `"admin-user-sign-out-2026-10-08"`

  - `"message-threads-2026-08-12"`

  - `"analytics-usage-cost-2026-08-24"`

  - `"experimental-claude-tag-2026-10-21"`

  - `"admin-ip-allowlist-2026-10-22"`

  - `"ce-claude-code-managed-settings-2026-10-06"`

  - `"ce-connectors-2026-09-16"`

  - `"ce-project-tags-2026-10-09"`

  - `"efs-2026-10-01"`

  - `"google-managed-data-controls-2026-09-01"`

  - `"mcp-client-2026-11-21"`

  - `"platform-efs-attestation-2026-11-05"`

  - `"resumption-2026-10-08"`

  - `"thinking-display-titles-2026-12-01"`

  - `"user-profiles-billing-2026-10-01"`

### Returns

- `BetaClaudeTagDeletedBundleDomain object`

  Confirms that a Bundle Domain was deleted.

  - `type: "bundle_domain_deleted"`

  - `bundle_domain_id: string`

    The identifier the Bundle Domain had.

### Errors

Any method can also return the general [HTTP errors](https://platform.claude.com/docs/en/api/errors?sdk=http).

Each code below is the value of `error.details.error_code` in the response body.

- `bundle_attachment_not_supported` (HTTP status 400)

  The Bundle has an attachment this API does not support editing, so the Bundle can be changed only in claude.ai.

- `bundle_on_call` (HTTP status 400)

  This Bundle is managed in claude.ai and can't be changed through the API.

- `domain_read_only` (HTTP status 400)

  The Bundle Domain is read-only.

- `api_key_scope_missing` (HTTP status 403)

  The API key lacks the scope the request needs: `read:claude_tag` for a read, `write:claude_tag` for a change.

- `claude_tag_writes_not_enabled` (HTTP status 403)

  Changes through the Claude Tag API are not enabled for the organization.

- `compliance_configuration_restricted` (HTTP status 403)

  The organization's compliance configuration does not let Claude Tag store anything new.

- `organization_level_scoped_api_key_required` (HTTP status 403)

  The credential is not a scoped API key that is bound at the organization level.

- `slack_channel_set_up_settings_conflict` (HTTP status 409)

  The request set the channel up, and something else then changed the channel or removed it. Nothing of `settings` was stored.

### Example

```bash
curl https://api.anthropic.com/v1/organizations/claude_tag/bundles/$BUNDLE_ID/domains/$DOMAIN_ID \
    -X DELETE \
    -H 'anthropic-version: 2026-10-21' \
    -H 'anthropic-beta: experimental-claude-tag-2026-10-21' \
    -H "Authorization: Bearer $ANTHROPIC_API_KEY"
```

#### Response (200)

```json
{
  "bundle_domain_id": "bundle_domain_id",
  "type": "bundle_domain_deleted"
}
```

## Domain types

### Beta Claude Tag Bundle Domain

- `BetaClaudeTagBundleDomain object`

  A network rule of a Bundle. It allows or blocks requests in the sessions that can use the Bundle.

  - `type: "bundle_domain"`

  - `id: string`

    The Bundle Domain's identifier. Starts with `apr_`.

  - `action: BetaClaudeTagBundleDomainAction`

    What happens to those requests.

    - `BetaClaudeTagBundleDomainAllow object`

      Let the requests through.

      - `type: "allow"`

    - `BetaClaudeTagBundleDomainBlock object`

      Refuse the requests.

      - `type: "block"`

  - `bundle_id: string`

    The Bundle's identifier. Starts with `capp_`.

  - `created_at: string`

    Time the Bundle Domain was created.

    format: date-time

  - `match: BetaClaudeTagBundleDomainMatch`

    The requests it covers.

    - `condition: string or null`

      A CEL expression that the requests also fit. Null when there is none. This API cannot set it.

    - `hosts: array of string`

      The hosts. An entry is a hostname, or `*.` followed by a domain, which covers the hosts under that domain and not the domain itself. `["*"]` covers every host. Never empty.

    - `methods: array of BetaClaudeTagBundleDomainMethod or null`

      The HTTP methods. Null for every method.

      - `"GET"`

      - `"HEAD"`

      - `"POST"`

      - `"PUT"`

      - `"PATCH"`

      - `"DELETE"`

      - `"OPTIONS"`

    - `path_patterns: array of string or null`

      RE2 regular expressions for the paths. Null for every path.

    - `ports: array of number or null`

      The ports. Null for every port.

  - `read_only: boolean`

    True when this API cannot update or delete the Bundle Domain.

  - `updated_at: string`

    Time of the last change to the Bundle Domain.

    format: date-time

### Beta Claude Tag Bundle Domain Action

- `BetaClaudeTagBundleDomainAction = BetaClaudeTagBundleDomainAllow or BetaClaudeTagBundleDomainBlock`

  What happens to the requests. More types can be added.

  - `BetaClaudeTagBundleDomainAllow object`

    Let the requests through.

    - `type: "allow"`

  - `BetaClaudeTagBundleDomainBlock object`

    Refuse the requests.

    - `type: "block"`

### Beta Claude Tag Bundle Domain Allow

- `BetaClaudeTagBundleDomainAllow object`

  Let the requests through.

  - `type: "allow"`

### Beta Claude Tag Bundle Domain Block

- `BetaClaudeTagBundleDomainBlock object`

  Refuse the requests.

  - `type: "block"`

### Beta Claude Tag Bundle Domain Match

- `BetaClaudeTagBundleDomainMatch object`

  The requests that a Bundle Domain covers: those that fit every field.

  - `condition: string or null`

    A CEL expression that the requests also fit. Null when there is none. This API cannot set it.

  - `hosts: array of string`

    The hosts. An entry is a hostname, or `*.` followed by a domain, which covers the hosts under that domain and not the domain itself. `["*"]` covers every host. Never empty.

  - `methods: array of BetaClaudeTagBundleDomainMethod or null`

    The HTTP methods. Null for every method.

    - `"GET"`

    - `"HEAD"`

    - `"POST"`

    - `"PUT"`

    - `"PATCH"`

    - `"DELETE"`

    - `"OPTIONS"`

  - `path_patterns: array of string or null`

    RE2 regular expressions for the paths. Null for every path.

  - `ports: array of number or null`

    The ports. Null for every port.

### Beta Claude Tag Bundle Domain Match Param

- `BetaClaudeTagBundleDomainMatchParam object`

  The requests to cover.

  - `hosts: array of string`

    The hosts. An entry is a hostname, or `*.` followed by a domain. `*.example.com` does not cover `example.com` itself. To allow every host, send `["*"]`. You cannot use `*` in a block or with other hosts.

  - `methods: optional array of BetaClaudeTagBundleDomainMethod or null`

    The HTTP methods. Null covers every method, including `POST` and `DELETE`. Defaults to `GET`, `HEAD`, and `OPTIONS` for an allow and to every method for a block.

    - `"GET"`

    - `"HEAD"`

    - `"POST"`

    - `"PUT"`

    - `"PATCH"`

    - `"DELETE"`

    - `"OPTIONS"`

  - `path_patterns: optional array of string or null`

    RE2 regular expressions for the paths. A pattern can match anywhere in the path. Null, the default, covers every path.

  - `ports: optional array of number or null`

    The port numbers. Defaults to `[443]` for an allow, and to null, which covers every port, for a block. It cannot be null for an allow.

### Beta Claude Tag Bundle Domain Match Update

- `BetaClaudeTagBundleDomainMatchUpdate object`

  The requests to cover. A field left out is unchanged.

  - `hosts: optional array of string`

    The hosts, as the whole list. An entry is a hostname, or `*.` followed by a domain. `*.example.com` does not cover `example.com` itself. To allow every host, send `["*"]`. You cannot use `*` in a block or with other hosts.

  - `methods: optional array of BetaClaudeTagBundleDomainMethod or null`

    The HTTP methods, as the whole list. Null covers every method, including `POST` and `DELETE`.

    - `"GET"`

    - `"HEAD"`

    - `"POST"`

    - `"PUT"`

    - `"PATCH"`

    - `"DELETE"`

    - `"OPTIONS"`

  - `path_patterns: optional array of string or null`

    RE2 regular expressions for the paths, as the whole list. A pattern can match anywhere in the path. Null covers every path.

  - `ports: optional array of number or null`

    The port numbers, as the whole list. Null covers every port. It cannot be null for an allow.

### Beta Claude Tag Bundle Domain Method

- `BetaClaudeTagBundleDomainMethod = "GET" or "HEAD" or "POST" or 4 more`

  An HTTP method.

  - `"GET"`

  - `"HEAD"`

  - `"POST"`

  - `"PUT"`

  - `"PATCH"`

  - `"DELETE"`

  - `"OPTIONS"`

### Beta Claude Tag Deleted Bundle Domain

- `BetaClaudeTagDeletedBundleDomain object`

  Confirms that a Bundle Domain was deleted.

  - `type: "bundle_domain_deleted"`

  - `bundle_domain_id: string`

    The identifier the Bundle Domain had.