---
title: Download Eligibility List
url: https://platform.claude.com/docs/en/api/beta/user_profiles/eligibility_lists/download
---

# Download Eligibility List

**GET** `/v1/user_profiles/eligibility_lists/{eligibility_list_id}/content`

Download the file of one version of an eligibility list. Compare the copy's length and SHA-256 with the version's `file.size_bytes` and `file.sha256`, and download again if either differs. Only platforms that Anthropic has approved for this can call it.

## Path parameters

- `eligibility_list_id: string`

  The ID of the version whose file to download (`elst_...`).

## Headers

- `"anthropic-version": optional string`

  The version of the Claude API you want to use.

  Read more about versioning and our version history [here](https://platform.claude.com/docs/en/api/versioning?sdk=http).

- `"anthropic-beta": optional array of AnthropicBeta`

  This endpoint is in beta: requests must send `platform-efs-attestation-2026-11-05` in this header.

  - `string`

  - `"computer-use-2024-10-22"`

  - `"computer-use-2025-01-24"`

  - `"output-128k-2025-02-19"`

  - `"mcp-client-2025-04-04"`

  - `"mcp-client-2025-11-20"`

  - `"dev-full-thinking-2025-05-14"`

  - `"interleaved-thinking-2025-05-14"`

  - `"code-execution-2025-05-22"`

  - `"context-1m-2025-08-07"`

  - `"context-management-2025-06-27"`

  - `"model-context-window-exceeded-2025-08-26"`

  - `"fast-mode-2026-02-01"`

  - `"output-300k-2026-03-24"`

  - `"user-profiles-2026-03-24"`

  - `"user-profiles-2026-08-18"`

  - `"user-profiles-2026-09-04"`

  - `"advisor-tool-2026-03-01"`

  - `"managed-agents-2026-04-01"`

  - `"dreaming-2026-04-21"`

  - `"thinking-token-count-2026-05-13"`

  - `"server-side-fallback-2026-06-01"`

  - `"server-side-fallback-2026-07-01"`

  - `"fallback-credit-2026-06-01"`

  - `"fallback-credit-2026-07-01"`

  - `"agent-memory-2026-07-22"`

  - `"mid-conversation-tool-changes-2026-07-01"`

  - `"compact-2026-01-12"`

  - `"computer-use-2025-11-24"`

  - `"mcp-tunnels-2026-06-22"`

  - `"structured-outputs-2025-11-13"`

  - `"task-budgets-2026-03-13"`

  - `"thinking-display-updates-2026-08-18"`

  - `"mid-conversation-output-config-2026-07-01"`

  - `"thinking-binding-controls-2026-08-01"`

  - `"mid-conversation-system-clear-at-2026-08-21"`

  - `"compact-2026-09-04"`

  - `"inline-tools-2026-09-15"`

  - `"mcp-client-2026-09-15"`

  - `"ce-plugins-2026-09-01"`

  - `"spend-limit-reads-2026-09-26"`

  - `"telemetry-destinations-2026-08-11"`

  - `"webhooks-2026-10-07"`

  - `"admin-user-sign-out-2026-10-08"`

  - `"message-threads-2026-08-12"`

  - `"analytics-usage-cost-2026-08-24"`

  - `"experimental-claude-tag-2026-10-21"`

  - `"admin-ip-allowlist-2026-10-22"`

  - `"ce-claude-code-managed-settings-2026-10-06"`

  - `"ce-connectors-2026-09-16"`

  - `"ce-project-tags-2026-10-09"`

  - `"efs-2026-10-01"`

  - `"google-managed-data-controls-2026-09-01"`

  - `"mcp-client-2026-11-21"`

  - `"platform-efs-attestation-2026-11-05"`

  - `"resumption-2026-10-08"`

  - `"thinking-display-titles-2026-12-01"`

  - `"user-profiles-billing-2026-10-01"`

- `"anthropic-workspace-id": optional string`

  Optional header to select the Workspace for this request. The value is a Workspace ID (for example, `wrkspc_011CZkZaBF1tNoB5wlCeusgy`).

  Only needed for credentials that can act on more than one Workspace. A credential that belongs to a specific Workspace may omit it; if sent, it must match that Workspace.

## Errors

Any method can also return the general [HTTP errors](https://platform.claude.com/docs/en/api/errors?sdk=http).

Each code below is the value of `error.details.error_code` in the response body.

- `eligibility_list_file_retired` (HTTP status 404)

  The version's file has been retired. List the versions again and download the newest.

- `eligibility_list_not_found` (HTTP status 404)

  No version of an eligibility list that the organization can read has this ID.

- `authorization_check_unavailable` (HTTP status 503)

  One of the organization's approvals from Anthropic could not be read right now, so nothing was done. Retry, after the `Retry-After` delay if the response gives one.

## Example

```bash
curl https://api.anthropic.com/v1/user_profiles/eligibility_lists/$ELIGIBILITY_LIST_ID/content \
    -H 'anthropic-version: 2026-10-21' \
    -H 'anthropic-beta: platform-efs-attestation-2026-11-05' \
    -H "Authorization: Bearer $ANTHROPIC_API_KEY"
```

## Example (Claude Platform on AWS)

```bash
curl https://aws-external-anthropic.$AWS_REGION.api.aws/v1/user_profiles/eligibility_lists/$ELIGIBILITY_LIST_ID/content \
    -H 'anthropic-version: 2026-10-21' \
    -H 'anthropic-beta: platform-efs-attestation-2026-11-05' \
    --aws-sigv4 "aws:amz:$AWS_REGION:aws-external-anthropic" \
    --user "$AWS_ACCESS_KEY_ID:$AWS_SECRET_ACCESS_KEY" \
    -H "x-amz-security-token: $AWS_SESSION_TOKEN" \
    -H "anthropic-workspace-id: $ANTHROPIC_AWS_WORKSPACE_ID"
```

## Example (Google Cloud, Anthropic managed)

```bash
curl https://claude.googleapis.com/v1/projects/$ANTHROPIC_GOOGLE_CLOUD_PROJECT/locations/global/claudeOrganization/invoke/v1/user_profiles/eligibility_lists/$ELIGIBILITY_LIST_ID/content \
    -H 'anthropic-version: 2026-10-21' \
    -H 'anthropic-beta: platform-efs-attestation-2026-11-05' \
    -H "Authorization: Bearer $(gcloud auth application-default print-access-token)"
```