---
title: Download File
url: https://platform.claude.com/docs/en/api/beta/files/download
---

# Download File

**GET** `/v1/files/{file_id}/content`

Download File

## Path parameters

- `file_id: string`

  ID of the File.

## Headers

- `"anthropic-version": optional string`

  The version of the Claude API you want to use.

  Read more about versioning and our version history [here](https://platform.claude.com/docs/en/api/versioning?sdk=http).

- `"anthropic-beta": optional array of AnthropicBeta`

  Optional header to specify the beta version(s) you want to use.

  - `string`

  - `"computer-use-2024-10-22"`

  - `"computer-use-2025-01-24"`

  - `"output-128k-2025-02-19"`

  - `"mcp-client-2025-04-04"`

  - `"mcp-client-2025-11-20"`

  - `"dev-full-thinking-2025-05-14"`

  - `"interleaved-thinking-2025-05-14"`

  - `"code-execution-2025-05-22"`

  - `"context-1m-2025-08-07"`

  - `"context-management-2025-06-27"`

  - `"model-context-window-exceeded-2025-08-26"`

  - `"fast-mode-2026-02-01"`

  - `"output-300k-2026-03-24"`

  - `"user-profiles-2026-03-24"`

  - `"user-profiles-2026-08-18"`

  - `"user-profiles-2026-09-04"`

  - `"advisor-tool-2026-03-01"`

  - `"managed-agents-2026-04-01"`

  - `"dreaming-2026-04-21"`

  - `"thinking-token-count-2026-05-13"`

  - `"server-side-fallback-2026-06-01"`

  - `"server-side-fallback-2026-07-01"`

  - `"fallback-credit-2026-06-01"`

  - `"fallback-credit-2026-07-01"`

  - `"agent-memory-2026-07-22"`

  - `"mid-conversation-tool-changes-2026-07-01"`

  - `"compact-2026-01-12"`

  - `"computer-use-2025-11-24"`

  - `"mcp-tunnels-2026-06-22"`

  - `"structured-outputs-2025-11-13"`

  - `"task-budgets-2026-03-13"`

  - `"thinking-display-updates-2026-08-18"`

  - `"mid-conversation-output-config-2026-07-01"`

  - `"thinking-binding-controls-2026-08-01"`

  - `"mid-conversation-system-clear-at-2026-08-21"`

  - `"compact-2026-09-04"`

  - `"inline-tools-2026-09-15"`

  - `"mcp-client-2026-09-15"`

  - `"ce-plugins-2026-09-01"`

  - `"spend-limit-reads-2026-09-26"`

  - `"telemetry-destinations-2026-08-11"`

  - `"webhooks-2026-10-07"`

  - `"admin-user-sign-out-2026-10-08"`

  - `"message-threads-2026-08-12"`

  - `"analytics-usage-cost-2026-08-24"`

  - `"experimental-claude-tag-2026-10-21"`

  - `"admin-ip-allowlist-2026-10-22"`

  - `"ce-claude-code-managed-settings-2026-10-06"`

  - `"ce-connectors-2026-09-16"`

  - `"ce-project-tags-2026-10-09"`

  - `"efs-2026-10-01"`

  - `"google-managed-data-controls-2026-09-01"`

  - `"mcp-client-2026-11-21"`

  - `"platform-efs-attestation-2026-11-05"`

  - `"resumption-2026-10-08"`

  - `"thinking-display-titles-2026-12-01"`

  - `"user-profiles-billing-2026-10-01"`

- `"anthropic-workspace-id": optional string`

  Optional header to select the Workspace for this request. The value is a Workspace ID (for example, `wrkspc_011CZkZaBF1tNoB5wlCeusgy`).

  Only needed for credentials that can act on more than one Workspace. A credential that belongs to a specific Workspace may omit it; if sent, it must match that Workspace.

## Errors

Any method can also return the general [HTTP errors](https://platform.claude.com/docs/en/api/errors?sdk=http).

Each code below is the value of `error.details.error_code` in the response body.

- `claude_code_key_creator_not_member` (HTTP status 400)

  The API key belongs to the Claude Code workspace, and the user who created it is no longer a member of the organization or of that workspace.

- `cmek_key_disabled` (HTTP status 400)

  The workspace's customer-managed encryption key is disabled or revoked. Re-enable the key, then retry.

- `cmek_key_network_blocked` (HTTP status 400)

  The key management service's network access controls blocked the request to the workspace's customer-managed encryption key. The key itself may be healthy.

- `file_not_downloadable` (HTTP status 400)

  The file has `downloadable: false`. Only files generated by a tool, such as the code execution tool, can be downloaded.

- `organization_on_hold` (HTTP status 400)

  Anthropic has disabled the organization for trust and safety reasons. An organization disabled for any other reason, such as billing, does not get this code. `appeal_url`, when present, is where the organization can appeal.

- `file_expired` (HTTP status 404)

  The file's `expires_at` has passed, so its content is no longer available.

## Example

```bash
curl https://api.anthropic.com/v1/files/$FILE_ID/content \
    -H 'anthropic-version: 2026-10-21' \
    -H "Authorization: Bearer $ANTHROPIC_API_KEY"
```

## Example (Claude Platform on AWS)

```bash
curl https://aws-external-anthropic.$AWS_REGION.api.aws/v1/files/$FILE_ID/content \
    -H 'anthropic-version: 2026-10-21' \
    --aws-sigv4 "aws:amz:$AWS_REGION:aws-external-anthropic" \
    --user "$AWS_ACCESS_KEY_ID:$AWS_SECRET_ACCESS_KEY" \
    -H "x-amz-security-token: $AWS_SESSION_TOKEN" \
    -H "anthropic-workspace-id: $ANTHROPIC_AWS_WORKSPACE_ID"
```

## Example (Google Cloud, Anthropic managed)

```bash
curl https://claude.googleapis.com/v1/projects/$ANTHROPIC_GOOGLE_CLOUD_PROJECT/locations/global/workspaces/$ANTHROPIC_GOOGLE_CLOUD_WORKSPACE_ID/invoke/v1/files/$FILE_ID/content \
    -H 'anthropic-version: 2026-10-21' \
    -H "Authorization: Bearer $(gcloud auth application-default print-access-token)"
```

## Example (Microsoft Foundry)

```bash
curl https://$ANTHROPIC_FOUNDRY_RESOURCE.services.ai.azure.com/anthropic/v1/files/$FILE_ID/content \
    -H 'anthropic-version: 2026-10-21' \
    -H "api-key: $ANTHROPIC_FOUNDRY_API_KEY"
```