---
title: Download Plugin Version Archive
url: https://platform.claude.com/docs/en/api/beta/organization/plugins/versions/download
---

# Download Plugin Version Archive

**GET** `/v1/organizations/plugins/{plugin_id}/versions/{version}/content`

Download one version's `.zip` archive, exactly as stored. Downloads of Plugins from
members' personal plugin marketplaces can be recorded on the Compliance API activity
feed.

The response body is the archive (`Content-Type: application/zip`), sent as an
attachment whose filename is derived from the Plugin's name; name saved files from
the IDs in the request path, since that filename is not unique.

**Accepted credentials:** an Admin API key with the `read:plugins` or `read:org_audit` scope, or a Compliance Access Key with the `read:compliance_org_data` scope. That scope is accepted only while the Compliance API is enabled.

Every read scope above (`read:plugins`, `read:org_audit`, and
`read:compliance_org_data`) can download the files of plugins in members' personal
marketplaces, including files that claude.ai's admin settings do not show, and a
`read:org_audit` or `read:compliance_org_data` key created for all of your parent
organization's linked organizations can do this in any organization under it that has
access to this API, by passing `organization_id`. The Compliance API activity feed can
record such a download as a `claude_plugin_archive_accessed` event, which identifies
the key, the plugin, the version, and the member. It does so only while activity
events are captured for the plugin's organization, and a record is not guaranteed even
then. The files are served whether or not the download is recorded. Downloads of
organization-owned plugins are not recorded.

**Rate limit:** 300 requests per minute for the organization the key was created in (the parent organization, if the key has no organization of its own), shared by all Plugins API `GET` and validation requests.

The `anthropic-beta: ce-plugins-2026-09-01` header is accepted but not required. A request without it must send `anthropic-version`. The Plugins API is available to Claude Enterprise organizations only. It is not available to Claude Platform (Claude Console) organizations, or to organizations with HIPAA readiness enabled.

## Path parameters

- `plugin_id: string`

  ID of the Plugin (prefixed `plugin_`).

- `version: string`

  ID of the Plugin Version (prefixed `pluginver_`). `latest` is not accepted here.

## Query parameters

- `organization_id: optional string`

  For a `read:org_audit` or `read:compliance_org_data` key created for all of a parent organization's linked organizations: a child organization of that parent to read instead of the organization the key was created in, given as the organization's UUID or its `org_`-prefixed ID. A value that is neither returns a 400; an organization that is not a child of the key's parent, or where the Plugins API is not available, returns a 404. Any other key may pass only its own organization's ID here; another organization returns a 404. A key with no organization of its own must always pass `organization_id`.

## Headers

- `"anthropic-version": optional string`

  The version of the Claude API you want to use.

  Read more about versioning and our version history [here](https://platform.claude.com/docs/en/api/versioning?sdk=http).

- `"anthropic-beta": optional array of AnthropicBeta`

  Optional header to specify the beta version(s) you want to use.

  - `string`

  - `"computer-use-2024-10-22"`

  - `"computer-use-2025-01-24"`

  - `"output-128k-2025-02-19"`

  - `"mcp-client-2025-04-04"`

  - `"mcp-client-2025-11-20"`

  - `"dev-full-thinking-2025-05-14"`

  - `"interleaved-thinking-2025-05-14"`

  - `"code-execution-2025-05-22"`

  - `"context-1m-2025-08-07"`

  - `"context-management-2025-06-27"`

  - `"model-context-window-exceeded-2025-08-26"`

  - `"fast-mode-2026-02-01"`

  - `"output-300k-2026-03-24"`

  - `"user-profiles-2026-03-24"`

  - `"user-profiles-2026-08-18"`

  - `"user-profiles-2026-09-04"`

  - `"advisor-tool-2026-03-01"`

  - `"managed-agents-2026-04-01"`

  - `"dreaming-2026-04-21"`

  - `"thinking-token-count-2026-05-13"`

  - `"server-side-fallback-2026-06-01"`

  - `"server-side-fallback-2026-07-01"`

  - `"fallback-credit-2026-06-01"`

  - `"fallback-credit-2026-07-01"`

  - `"agent-memory-2026-07-22"`

  - `"mid-conversation-tool-changes-2026-07-01"`

  - `"compact-2026-01-12"`

  - `"computer-use-2025-11-24"`

  - `"mcp-tunnels-2026-06-22"`

  - `"structured-outputs-2025-11-13"`

  - `"task-budgets-2026-03-13"`

  - `"thinking-display-updates-2026-08-18"`

  - `"mid-conversation-output-config-2026-07-01"`

  - `"thinking-binding-controls-2026-08-01"`

  - `"mid-conversation-system-clear-at-2026-08-21"`

  - `"compact-2026-09-04"`

  - `"inline-tools-2026-09-15"`

  - `"mcp-client-2026-09-15"`

  - `"ce-plugins-2026-09-01"`

  - `"spend-limit-reads-2026-09-26"`

  - `"telemetry-destinations-2026-08-11"`

  - `"webhooks-2026-10-07"`

  - `"admin-user-sign-out-2026-10-08"`

  - `"message-threads-2026-08-12"`

  - `"analytics-usage-cost-2026-08-24"`

  - `"experimental-claude-tag-2026-10-21"`

  - `"admin-ip-allowlist-2026-10-22"`

  - `"ce-claude-code-managed-settings-2026-10-06"`

  - `"ce-connectors-2026-09-16"`

  - `"ce-project-tags-2026-10-09"`

  - `"efs-2026-10-01"`

  - `"google-managed-data-controls-2026-09-01"`

  - `"mcp-client-2026-11-21"`

  - `"platform-efs-attestation-2026-11-05"`

  - `"resumption-2026-10-08"`

  - `"thinking-display-titles-2026-12-01"`

  - `"user-profiles-billing-2026-10-01"`

## Errors

Any method can also return the general [HTTP errors](https://platform.claude.com/docs/en/api/errors?sdk=http).

Each code below is the value of `error.details.error_code` in the response body.

- `cmek_key_disabled` (HTTP status 400)

  The workspace's customer-managed encryption key is disabled or revoked. Re-enable the key, then retry.

- `cmek_key_network_blocked` (HTTP status 400)

  The key management service's network access controls blocked the request to the workspace's customer-managed encryption key. The key itself may be healthy.

- `sandbox_egress_restricted` (HTTP status 403)

  The request came from a Claude sandbox with restricted network access, which is not allowed to make this request. Send it from outside the sandbox, or from a sandbox with unrestricted network access.

## Example

```bash
curl https://api.anthropic.com/v1/organizations/plugins/$PLUGIN_ID/versions/$VERSION/content \
    -H 'anthropic-version: 2026-10-21' \
    -H "Authorization: Bearer $ANTHROPIC_API_KEY"
```