---
title: Download Skill Version Content
url: https://platform.claude.com/docs/en/api/beta/skills/versions/download
---

# Download Skill Version Content

**GET** `/v1/skills/{skill_id}/versions/{version}/content`

Download a skill version's content as a zip archive.

## Path parameters

- `skill_id: string`

  Unique identifier for the skill.

  The format and length of IDs may change over time.

- `version: string`

  Identifies the skill version by its version ID.

  Requests carrying the `skills-2025-10-02` beta header address versions by their Unix epoch timestamp instead (e.g., "1759178010641129").

## Headers

- `"anthropic-version": optional string`

  The version of the Claude API you want to use.

  Read more about versioning and our version history [here](https://platform.claude.com/docs/en/api/versioning?sdk=http).

- `"anthropic-beta": optional array of AnthropicBeta`

  Optional header to specify the beta version(s) you want to use.

  - `string`

  - `"computer-use-2024-10-22"`

  - `"computer-use-2025-01-24"`

  - `"output-128k-2025-02-19"`

  - `"mcp-client-2025-04-04"`

  - `"mcp-client-2025-11-20"`

  - `"dev-full-thinking-2025-05-14"`

  - `"interleaved-thinking-2025-05-14"`

  - `"code-execution-2025-05-22"`

  - `"context-1m-2025-08-07"`

  - `"context-management-2025-06-27"`

  - `"model-context-window-exceeded-2025-08-26"`

  - `"fast-mode-2026-02-01"`

  - `"output-300k-2026-03-24"`

  - `"user-profiles-2026-03-24"`

  - `"user-profiles-2026-08-18"`

  - `"user-profiles-2026-09-04"`

  - `"advisor-tool-2026-03-01"`

  - `"managed-agents-2026-04-01"`

  - `"dreaming-2026-04-21"`

  - `"thinking-token-count-2026-05-13"`

  - `"server-side-fallback-2026-06-01"`

  - `"server-side-fallback-2026-07-01"`

  - `"fallback-credit-2026-06-01"`

  - `"fallback-credit-2026-07-01"`

  - `"agent-memory-2026-07-22"`

  - `"mid-conversation-tool-changes-2026-07-01"`

  - `"compact-2026-01-12"`

  - `"computer-use-2025-11-24"`

  - `"mcp-tunnels-2026-06-22"`

  - `"structured-outputs-2025-11-13"`

  - `"task-budgets-2026-03-13"`

  - `"thinking-display-updates-2026-08-18"`

  - `"mid-conversation-output-config-2026-07-01"`

  - `"thinking-binding-controls-2026-08-01"`

  - `"mid-conversation-system-clear-at-2026-08-21"`

  - `"compact-2026-09-04"`

  - `"inline-tools-2026-09-15"`

  - `"mcp-client-2026-09-15"`

  - `"ce-plugins-2026-09-01"`

  - `"spend-limit-reads-2026-09-26"`

  - `"telemetry-destinations-2026-08-11"`

  - `"webhooks-2026-10-07"`

  - `"admin-user-sign-out-2026-10-08"`

  - `"message-threads-2026-08-12"`

  - `"analytics-usage-cost-2026-08-24"`

  - `"experimental-claude-tag-2026-10-21"`

  - `"admin-ip-allowlist-2026-10-22"`

  - `"ce-claude-code-managed-settings-2026-10-06"`

  - `"ce-connectors-2026-09-16"`

  - `"ce-project-tags-2026-10-09"`

  - `"efs-2026-10-01"`

  - `"google-managed-data-controls-2026-09-01"`

  - `"mcp-client-2026-11-21"`

  - `"platform-efs-attestation-2026-11-05"`

  - `"resumption-2026-10-08"`

  - `"thinking-display-titles-2026-12-01"`

  - `"user-profiles-billing-2026-10-01"`

- `"anthropic-workspace-id": optional string`

  Optional header to select the Workspace for this request. The value is a Workspace ID (for example, `wrkspc_011CZkZaBF1tNoB5wlCeusgy`).

  Only needed for credentials that can act on more than one Workspace. A credential that belongs to a specific Workspace may omit it; if sent, it must match that Workspace.

## Example

```bash
curl https://api.anthropic.com/v1/skills/$SKILL_ID/versions/$VERSION/content \
    -H 'anthropic-version: 2026-10-21' \
    -H "Authorization: Bearer $ANTHROPIC_API_KEY"
```

## Example (Claude Platform on AWS)

```bash
curl https://aws-external-anthropic.$AWS_REGION.api.aws/v1/skills/$SKILL_ID/versions/$VERSION/content \
    -H 'anthropic-version: 2026-10-21' \
    --aws-sigv4 "aws:amz:$AWS_REGION:aws-external-anthropic" \
    --user "$AWS_ACCESS_KEY_ID:$AWS_SECRET_ACCESS_KEY" \
    -H "x-amz-security-token: $AWS_SESSION_TOKEN" \
    -H "anthropic-workspace-id: $ANTHROPIC_AWS_WORKSPACE_ID"
```

## Example (Google Cloud, Anthropic managed)

```bash
curl https://claude.googleapis.com/v1/projects/$ANTHROPIC_GOOGLE_CLOUD_PROJECT/locations/global/workspaces/$ANTHROPIC_GOOGLE_CLOUD_WORKSPACE_ID/invoke/v1/skills/$SKILL_ID/versions/$VERSION/content \
    -H 'anthropic-version: 2026-10-21' \
    -H "Authorization: Bearer $(gcloud auth application-default print-access-token)"
```

## Example (Microsoft Foundry)

```bash
curl https://$ANTHROPIC_FOUNDRY_RESOURCE.services.ai.azure.com/anthropic/v1/skills/$SKILL_ID/versions/$VERSION/content \
    -H 'anthropic-version: 2026-10-21' \
    -H "api-key: $ANTHROPIC_FOUNDRY_API_KEY"
```