---
title: Dreams
url: https://platform.claude.com/docs/en/api/beta/dreams
---

# Dreams

## Create a Dream

**POST** `/v1/dreams`

Start an asynchronous job that uses past sessions to produce a reorganized version of a memory store and get back the dream to poll for the result.

By default the dream writes its result to a new memory store and doesn't change the input memory store. The response has `status` set to `pending` and an empty `outputs` array. Poll the dream until `status` is `completed`, `failed`, or `canceled`.

See the [Dreams guide](https://platform.claude.com/docs/en/managed-agents/dreams?sdk=http#create-a-dream) to learn more about creating dreams.

### Headers

- `"anthropic-version": optional string`

  The version of the Claude API you want to use.

  Read more about versioning and our version history [here](https://platform.claude.com/docs/en/api/versioning?sdk=http).

- `"anthropic-beta": optional array of AnthropicBeta`

  This endpoint is in beta: requests must send `dreaming-2026-04-21` in this header.

  - `string`

  - `"computer-use-2024-10-22"`

  - `"computer-use-2025-01-24"`

  - `"output-128k-2025-02-19"`

  - `"mcp-client-2025-04-04"`

  - `"mcp-client-2025-11-20"`

  - `"dev-full-thinking-2025-05-14"`

  - `"interleaved-thinking-2025-05-14"`

  - `"code-execution-2025-05-22"`

  - `"context-1m-2025-08-07"`

  - `"context-management-2025-06-27"`

  - `"model-context-window-exceeded-2025-08-26"`

  - `"fast-mode-2026-02-01"`

  - `"output-300k-2026-03-24"`

  - `"user-profiles-2026-03-24"`

  - `"user-profiles-2026-08-18"`

  - `"user-profiles-2026-09-04"`

  - `"advisor-tool-2026-03-01"`

  - `"managed-agents-2026-04-01"`

  - `"dreaming-2026-04-21"`

  - `"thinking-token-count-2026-05-13"`

  - `"server-side-fallback-2026-06-01"`

  - `"server-side-fallback-2026-07-01"`

  - `"fallback-credit-2026-06-01"`

  - `"fallback-credit-2026-07-01"`

  - `"agent-memory-2026-07-22"`

  - `"mid-conversation-tool-changes-2026-07-01"`

  - `"compact-2026-01-12"`

  - `"computer-use-2025-11-24"`

  - `"mcp-tunnels-2026-06-22"`

  - `"structured-outputs-2025-11-13"`

  - `"task-budgets-2026-03-13"`

  - `"thinking-display-updates-2026-08-18"`

  - `"mid-conversation-output-config-2026-07-01"`

  - `"thinking-binding-controls-2026-08-01"`

  - `"mid-conversation-system-clear-at-2026-08-21"`

  - `"compact-2026-09-04"`

  - `"inline-tools-2026-09-15"`

  - `"mcp-client-2026-09-15"`

  - `"ce-plugins-2026-09-01"`

  - `"spend-limit-reads-2026-09-26"`

  - `"telemetry-destinations-2026-08-11"`

  - `"webhooks-2026-10-07"`

  - `"admin-user-sign-out-2026-10-08"`

  - `"message-threads-2026-08-12"`

  - `"analytics-usage-cost-2026-08-24"`

  - `"experimental-claude-tag-2026-10-21"`

  - `"admin-ip-allowlist-2026-10-22"`

  - `"ce-claude-code-managed-settings-2026-10-06"`

  - `"ce-connectors-2026-09-16"`

  - `"ce-project-tags-2026-10-09"`

  - `"efs-2026-10-01"`

  - `"google-managed-data-controls-2026-09-01"`

  - `"mcp-client-2026-11-21"`

  - `"platform-efs-attestation-2026-11-05"`

  - `"resumption-2026-10-08"`

  - `"thinking-display-titles-2026-12-01"`

  - `"user-profiles-billing-2026-10-01"`

- `"anthropic-workspace-id": optional string`

  Optional header to select the Workspace for this request. The value is a Workspace ID (for example, `wrkspc_011CZkZaBF1tNoB5wlCeusgy`).

  Only needed for credentials that can act on more than one Workspace. A credential that belongs to a specific Workspace may omit it; if sent, it must match that Workspace.

### Body parameters

- `inputs: array of BetaDreamInput`

  The memory store and sessions for the dream to read, as exactly one `memory_store` entry and exactly one `sessions` entry.

  - `BetaDreamMemoryStoreInput object`

    The memory store that a dream reads, given as an entry in `inputs`.

    With `output_behavior` set to `update_existing`, the dream writes its result into this memory store. Otherwise the dream doesn't change it.

    - `type: "memory_store"`

    - `memory_store_id: string`

      The ID of the memory store for the dream to read (`memstore_...`).

      The memory store must be in the same workspace as the dream and must not be archived.

      minLength: 1

  - `BetaDreamSessionsInput object`

    The sessions that a dream reads, given as an entry in `inputs`.

    - `type: "sessions"`

    - `session_ids: array of string`

      The IDs of the sessions whose transcripts the dream reads (`sesn_...`).

      Give 1 to 100 IDs, with no duplicates. Each session must be in the same workspace as the dream. Responses list the IDs in sorted order.

- `model: string or BetaDreamModelConfigParam`

  The model that runs a dream, given as a model ID or as an object with `id` and `speed`.

  In the object form, `speed` can only be `standard`.

  The [Availability section of the Dreams guide](https://platform.claude.com/docs/en/managed-agents/dreams?sdk=http#feature-availability) lists the supported models.

  - `string`

  - `BetaDreamModelConfigParam object`

    The object form of `model` in a request to create a dream.

    - `id: string`

      The ID of the model to run the dream with.

      The ID can be 1 to 256 characters long.

      The [Availability section of the Dreams guide](https://platform.claude.com/docs/en/managed-agents/dreams?sdk=http#feature-availability) lists the supported models.

      minLength: 1, maxLength: 256

    - `speed: optional "standard" or "fast" or null`

      How fast the model generates output for the dream. Defaults to `standard`.

      Dreams accept only `standard`.

      - `"standard"`

      - `"fast"`

- `instructions: optional string or null`

  Guidance that steers how the dream reads the sessions and organizes the output memory store, from 1 to 4,096 characters.

  See the [Dreams guide](https://platform.claude.com/docs/en/managed-agents/dreams?sdk=http#steer-with-instructions) for what kinds of instructions work well.

  minLength: 1, maxLength: 4096

- `output_behavior: optional BetaOutputBehavior`

  Which memory store a dream writes its result to. Defaults to `create_new` when left out of a create request.

  - `BetaOutputBehaviorCreateNew object`

    Write the result to a new memory store that starts as a copy of the input memory store. This is the default.

    The new memory store is in the same workspace as the dream. The dream doesn't change the input memory store.

    - `type: "create_new"`

  - `BetaOutputBehaviorUpdateExisting object`

    Write the result into the input memory store instead of a new memory store.

    The credential must be allowed to write memory stores, or the request returns a 403 error. While another `update_existing` dream on the same memory store hasn't fully stopped, the request returns a 409 error.

    - `type: "update_existing"`

    - `memory_store_id: string`

      The ID of the memory store for the dream to write its result to (`memstore_...`). It must be the memory store in the `memory_store` entry of `inputs`.

      minLength: 1

### Returns

- `BetaDream object`

  An asynchronous job that reads a memory store and past sessions, then writes a reorganized version of that memory store.

  By default the dream writes its result to a new memory store and doesn't change the input memory store. With `output_behavior` set to `update_existing`, it writes its result into the input memory store instead.

  The Dreams API is in research preview: the request and response shapes are volatile and may change without the deprecation period that applies to stable endpoints.

  See the [Dreams guide](https://platform.claude.com/docs/en/managed-agents/dreams?sdk=http#how-it-works) for what a dream reads and produces.

  - `type: "dream"`

  - `id: string`

    The unique ID of the dream (`drm_...`).

  - `archived_at: string or null`

    When the dream was archived, in RFC 3339, or `null` if it hasn't been archived.

    format: date-time

  - `created_at: string`

    When the dream was created, in RFC 3339.

    Lists of dreams are sorted by this time, newest first.

    format: date-time

  - `ended_at: string or null`

    When the dream reached `completed`, `failed`, or `canceled`, in RFC 3339, or `null` if it is still `pending` or `running`.

    format: date-time

  - `error: BetaDreamErrorObject or null`

    Why the dream failed, or `null` if `status` isn't `failed`.

    - `type: string`

      A code for why the dream failed, such as `timeout` or `internal_error`.

      The [Dreams guide](https://platform.claude.com/docs/en/managed-agents/dreams?sdk=http#errors) lists common error codes and when they occur.

    - `message: string`

      A human-readable explanation of why the dream failed.

  - `inputs: array of BetaDreamInput`

    The sources that the dream reads, from the request that created it.

    - `BetaDreamMemoryStoreInput object`

      The memory store that a dream reads, given as an entry in `inputs`.

      With `output_behavior` set to `update_existing`, the dream writes its result into this memory store. Otherwise the dream doesn't change it.

      - `type: "memory_store"`

      - `memory_store_id: string`

        The ID of the memory store for the dream to read (`memstore_...`).

        The memory store must be in the same workspace as the dream and must not be archived.

        minLength: 1

    - `BetaDreamSessionsInput object`

      The sessions that a dream reads, given as an entry in `inputs`.

      - `type: "sessions"`

      - `session_ids: array of string`

        The IDs of the sessions whose transcripts the dream reads (`sesn_...`).

        Give 1 to 100 IDs, with no duplicates. Each session must be in the same workspace as the dream. Responses list the IDs in sorted order.

  - `instructions: string or null`

    The guidance given when the dream was created, or `null` if none was given.

  - `model: BetaDreamModelConfig`

    The model that runs a dream, from the request that created it.

    The dream uses this model for all of its work. The response always gives the model as an object, even if the request gave only a model ID.

    - `id: string`

      The ID of the model that runs the dream, as given in the request that created it.

      minLength: 1, maxLength: 256

    - `speed: optional "standard" or "fast"`

      How fast the model generates output for the dream. Always `standard`.

      - `"standard"`

      - `"fast"`

  - `output_behavior: BetaOutputBehavior`

    Where the dream writes its result, as set in the request that created the dream. If that request left out `output_behavior`, the dream used the `create_new` behavior.

    - `BetaOutputBehaviorCreateNew object`

      Write the result to a new memory store that starts as a copy of the input memory store. This is the default.

      The new memory store is in the same workspace as the dream. The dream doesn't change the input memory store.

      - `type: "create_new"`

    - `BetaOutputBehaviorUpdateExisting object`

      Write the result into the input memory store instead of a new memory store.

      The credential must be allowed to write memory stores, or the request returns a 403 error. While another `update_existing` dream on the same memory store hasn't fully stopped, the request returns a 409 error.

      - `type: "update_existing"`

      - `memory_store_id: string`

        The ID of the memory store for the dream to write its result to (`memstore_...`). It must be the memory store in the `memory_store` entry of `inputs`.

        minLength: 1

  - `outputs: array of BetaDreamOutput`

    The memory store that holds the dream's result, as a one-item array, or an empty array until the dream records that memory store.

    The array is empty while the dream is `pending` and for a short time after it starts `running`. It can stay empty if the dream fails or is canceled before then. The memory store holds the complete result only once `status` is `completed`.

    See the [Dreams guide](https://platform.claude.com/docs/en/managed-agents/dreams?sdk=http#use-the-output) for how to review and use the result.

    - `type: "memory_store"`

    - `memory_store_id: string`

      The ID of the memory store that the dream writes its result to (`memstore_...`).

      With `output_behavior` set to `create_new`, this is a new memory store. With `update_existing`, it is the input memory store.

  - `session_id: string or null`

    The ID of the session that runs the dream (`sesn_...`), or `null` if that session hasn't started.

    Stream that session's events to follow what the dream reads and writes.

    See the [Dreams guide](https://platform.claude.com/docs/en/managed-agents/dreams?sdk=http#watch-the-pipeline-run) for how to watch a running dream.

  - `status: BetaDreamStatus`

    Where a dream is in its lifecycle.

    `completed`, `failed`, and `canceled` are final: once a dream has one of these statuses, its status doesn't change again.

    See the [Dreams guide](https://platform.claude.com/docs/en/managed-agents/dreams?sdk=http#lifecycle) for what each status means.

    - `"pending"`

      The dream is waiting to start and hasn't read its inputs yet.

      `outputs` is empty and every `usage` count is zero.

    - `"running"`

      The dream is reading its inputs and writing its result.

      `usage` updates while the dream has this status.

    - `"completed"`

      The dream finished and its output memory store holds the complete result.

    - `"failed"`

      The dream stopped with an error, which `error` describes.

      If `outputs` references a memory store, that memory store keeps what the dream wrote before it stopped.

    - `"canceled"`

      A cancel request stopped the dream before it reached `completed` or `failed`.

      If `outputs` references a memory store, that memory store keeps what the dream wrote. `usage` can keep changing after the cancel.

  - `usage: BetaDreamUsage`

    The dream's token counts, which stop changing once its `status` is `completed` or `failed`. After a cancel, they can keep changing.

    - `cache_creation_input_tokens: number`

      The dream's input tokens that were written to the prompt cache, for both the 5-minute and 1-hour cache durations.

      format: int32

    - `cache_read_input_tokens: number`

      The dream's input tokens that were read from the prompt cache.

      format: int32

    - `input_tokens: number`

      The dream's input tokens that weren't read from or written to the prompt cache.

      format: int32

    - `output_tokens: number`

      The tokens that the model generated for the dream.

      format: int32

### Example

```bash
curl https://api.anthropic.com/v1/dreams \
    -H 'Content-Type: application/json' \
    -H 'anthropic-version: 2026-10-21' \
    -H 'anthropic-beta: dreaming-2026-04-21' \
    -H "Authorization: Bearer $ANTHROPIC_API_KEY" \
    -d '{
          "inputs": [
            {
              "memory_store_id": "x",
              "type": "memory_store"
            }
          ],
          "model": "string"
        }'
```

#### Response (200)

```json
{
  "id": "id",
  "archived_at": "2019-12-27T18:11:19.117Z",
  "created_at": "2019-12-27T18:11:19.117Z",
  "ended_at": "2019-12-27T18:11:19.117Z",
  "error": {
    "message": "message",
    "type": "type"
  },
  "inputs": [
    {
      "memory_store_id": "x",
      "type": "memory_store"
    }
  ],
  "instructions": "instructions",
  "model": {
    "id": "x",
    "speed": "standard"
  },
  "output_behavior": {
    "type": "create_new"
  },
  "outputs": [
    {
      "memory_store_id": "memory_store_id",
      "type": "memory_store"
    }
  ],
  "session_id": "session_id",
  "status": "pending",
  "type": "dream",
  "usage": {
    "cache_creation_input_tokens": 0,
    "cache_read_input_tokens": 0,
    "input_tokens": 0,
    "output_tokens": 0
  }
}
```

### Example (Claude Platform on AWS)

```bash
curl https://aws-external-anthropic.$AWS_REGION.api.aws/v1/dreams \
    -H 'Content-Type: application/json' \
    -H 'anthropic-version: 2026-10-21' \
    -H 'anthropic-beta: dreaming-2026-04-21' \
    --aws-sigv4 "aws:amz:$AWS_REGION:aws-external-anthropic" \
    --user "$AWS_ACCESS_KEY_ID:$AWS_SECRET_ACCESS_KEY" \
    -H "x-amz-security-token: $AWS_SESSION_TOKEN" \
    -H "anthropic-workspace-id: $ANTHROPIC_AWS_WORKSPACE_ID" \
    -d '{
          "inputs": [
            {
              "memory_store_id": "x",
              "type": "memory_store"
            }
          ],
          "model": "string"
        }'
```

### Example (Google Cloud, Anthropic managed)

```bash
curl https://claude.googleapis.com/v1/projects/$ANTHROPIC_GOOGLE_CLOUD_PROJECT/locations/global/workspaces/$ANTHROPIC_GOOGLE_CLOUD_WORKSPACE_ID/invoke/v1/dreams \
    -H 'Content-Type: application/json' \
    -H 'anthropic-version: 2026-10-21' \
    -H 'anthropic-beta: dreaming-2026-04-21' \
    -H "Authorization: Bearer $(gcloud auth application-default print-access-token)" \
    -d '{
          "inputs": [
            {
              "memory_store_id": "x",
              "type": "memory_store"
            }
          ],
          "model": "string"
        }'
```

## List Dreams

**GET** `/v1/dreams`

List the dreams in the workspace, newest first.

Archived dreams are left out unless `include_archived` is `true`.

See the [Dreams guide](https://platform.claude.com/docs/en/managed-agents/dreams?sdk=http#list-dreams) for how to page through dreams.

### Query parameters

- `"created_at[gt]": optional string`

  Return only dreams created after this time (exclusive), in RFC 3339.

  format: date-time

- `"created_at[lt]": optional string`

  Return only dreams created before this time (exclusive), in RFC 3339.

  format: date-time

- `include_archived: optional boolean`

  Whether to include archived dreams. Defaults to `false`.

- `limit: optional number`

  The maximum number of dreams to return, from 1 to 100. Defaults to 20.

  format: int32, maximum: 100

- `page: optional string`

  The cursor for the page to return, taken from `next_page` in a previous response.

  Leave it out to get the first page.

- `"statuses[]": optional array of BetaDreamStatus`

  Return only dreams that have one of these statuses.

  Repeat the parameter to give more than one status. Leave it out to return dreams of every status.

  - `"pending"`

    The dream is waiting to start and hasn't read its inputs yet.

    `outputs` is empty and every `usage` count is zero.

  - `"running"`

    The dream is reading its inputs and writing its result.

    `usage` updates while the dream has this status.

  - `"completed"`

    The dream finished and its output memory store holds the complete result.

  - `"failed"`

    The dream stopped with an error, which `error` describes.

    If `outputs` references a memory store, that memory store keeps what the dream wrote before it stopped.

  - `"canceled"`

    A cancel request stopped the dream before it reached `completed` or `failed`.

    If `outputs` references a memory store, that memory store keeps what the dream wrote. `usage` can keep changing after the cancel.

### Headers

- `"anthropic-version": optional string`

  The version of the Claude API you want to use.

  Read more about versioning and our version history [here](https://platform.claude.com/docs/en/api/versioning?sdk=http).

- `"anthropic-beta": optional array of AnthropicBeta`

  This endpoint is in beta: requests must send `dreaming-2026-04-21` in this header.

  - `string`

  - `"computer-use-2024-10-22"`

  - `"computer-use-2025-01-24"`

  - `"output-128k-2025-02-19"`

  - `"mcp-client-2025-04-04"`

  - `"mcp-client-2025-11-20"`

  - `"dev-full-thinking-2025-05-14"`

  - `"interleaved-thinking-2025-05-14"`

  - `"code-execution-2025-05-22"`

  - `"context-1m-2025-08-07"`

  - `"context-management-2025-06-27"`

  - `"model-context-window-exceeded-2025-08-26"`

  - `"fast-mode-2026-02-01"`

  - `"output-300k-2026-03-24"`

  - `"user-profiles-2026-03-24"`

  - `"user-profiles-2026-08-18"`

  - `"user-profiles-2026-09-04"`

  - `"advisor-tool-2026-03-01"`

  - `"managed-agents-2026-04-01"`

  - `"dreaming-2026-04-21"`

  - `"thinking-token-count-2026-05-13"`

  - `"server-side-fallback-2026-06-01"`

  - `"server-side-fallback-2026-07-01"`

  - `"fallback-credit-2026-06-01"`

  - `"fallback-credit-2026-07-01"`

  - `"agent-memory-2026-07-22"`

  - `"mid-conversation-tool-changes-2026-07-01"`

  - `"compact-2026-01-12"`

  - `"computer-use-2025-11-24"`

  - `"mcp-tunnels-2026-06-22"`

  - `"structured-outputs-2025-11-13"`

  - `"task-budgets-2026-03-13"`

  - `"thinking-display-updates-2026-08-18"`

  - `"mid-conversation-output-config-2026-07-01"`

  - `"thinking-binding-controls-2026-08-01"`

  - `"mid-conversation-system-clear-at-2026-08-21"`

  - `"compact-2026-09-04"`

  - `"inline-tools-2026-09-15"`

  - `"mcp-client-2026-09-15"`

  - `"ce-plugins-2026-09-01"`

  - `"spend-limit-reads-2026-09-26"`

  - `"telemetry-destinations-2026-08-11"`

  - `"webhooks-2026-10-07"`

  - `"admin-user-sign-out-2026-10-08"`

  - `"message-threads-2026-08-12"`

  - `"analytics-usage-cost-2026-08-24"`

  - `"experimental-claude-tag-2026-10-21"`

  - `"admin-ip-allowlist-2026-10-22"`

  - `"ce-claude-code-managed-settings-2026-10-06"`

  - `"ce-connectors-2026-09-16"`

  - `"ce-project-tags-2026-10-09"`

  - `"efs-2026-10-01"`

  - `"google-managed-data-controls-2026-09-01"`

  - `"mcp-client-2026-11-21"`

  - `"platform-efs-attestation-2026-11-05"`

  - `"resumption-2026-10-08"`

  - `"thinking-display-titles-2026-12-01"`

  - `"user-profiles-billing-2026-10-01"`

- `"anthropic-workspace-id": optional string`

  Optional header to select the Workspace for this request. The value is a Workspace ID (for example, `wrkspc_011CZkZaBF1tNoB5wlCeusgy`).

  Only needed for credentials that can act on more than one Workspace. A credential that belongs to a specific Workspace may omit it; if sent, it must match that Workspace.

### Returns

- `data: array of BetaDream`

  The dreams on this page, newest first.

  - `type: "dream"`

  - `id: string`

    The unique ID of the dream (`drm_...`).

  - `archived_at: string or null`

    When the dream was archived, in RFC 3339, or `null` if it hasn't been archived.

    format: date-time

  - `created_at: string`

    When the dream was created, in RFC 3339.

    Lists of dreams are sorted by this time, newest first.

    format: date-time

  - `ended_at: string or null`

    When the dream reached `completed`, `failed`, or `canceled`, in RFC 3339, or `null` if it is still `pending` or `running`.

    format: date-time

  - `error: BetaDreamErrorObject or null`

    Why the dream failed, or `null` if `status` isn't `failed`.

    - `type: string`

      A code for why the dream failed, such as `timeout` or `internal_error`.

      The [Dreams guide](https://platform.claude.com/docs/en/managed-agents/dreams?sdk=http#errors) lists common error codes and when they occur.

    - `message: string`

      A human-readable explanation of why the dream failed.

  - `inputs: array of BetaDreamInput`

    The sources that the dream reads, from the request that created it.

    - `BetaDreamMemoryStoreInput object`

      The memory store that a dream reads, given as an entry in `inputs`.

      With `output_behavior` set to `update_existing`, the dream writes its result into this memory store. Otherwise the dream doesn't change it.

      - `type: "memory_store"`

      - `memory_store_id: string`

        The ID of the memory store for the dream to read (`memstore_...`).

        The memory store must be in the same workspace as the dream and must not be archived.

        minLength: 1

    - `BetaDreamSessionsInput object`

      The sessions that a dream reads, given as an entry in `inputs`.

      - `type: "sessions"`

      - `session_ids: array of string`

        The IDs of the sessions whose transcripts the dream reads (`sesn_...`).

        Give 1 to 100 IDs, with no duplicates. Each session must be in the same workspace as the dream. Responses list the IDs in sorted order.

  - `instructions: string or null`

    The guidance given when the dream was created, or `null` if none was given.

  - `model: BetaDreamModelConfig`

    The model that runs a dream, from the request that created it.

    The dream uses this model for all of its work. The response always gives the model as an object, even if the request gave only a model ID.

    - `id: string`

      The ID of the model that runs the dream, as given in the request that created it.

      minLength: 1, maxLength: 256

    - `speed: optional "standard" or "fast"`

      How fast the model generates output for the dream. Always `standard`.

      - `"standard"`

      - `"fast"`

  - `output_behavior: BetaOutputBehavior`

    Where the dream writes its result, as set in the request that created the dream. If that request left out `output_behavior`, the dream used the `create_new` behavior.

    - `BetaOutputBehaviorCreateNew object`

      Write the result to a new memory store that starts as a copy of the input memory store. This is the default.

      The new memory store is in the same workspace as the dream. The dream doesn't change the input memory store.

      - `type: "create_new"`

    - `BetaOutputBehaviorUpdateExisting object`

      Write the result into the input memory store instead of a new memory store.

      The credential must be allowed to write memory stores, or the request returns a 403 error. While another `update_existing` dream on the same memory store hasn't fully stopped, the request returns a 409 error.

      - `type: "update_existing"`

      - `memory_store_id: string`

        The ID of the memory store for the dream to write its result to (`memstore_...`). It must be the memory store in the `memory_store` entry of `inputs`.

        minLength: 1

  - `outputs: array of BetaDreamOutput`

    The memory store that holds the dream's result, as a one-item array, or an empty array until the dream records that memory store.

    The array is empty while the dream is `pending` and for a short time after it starts `running`. It can stay empty if the dream fails or is canceled before then. The memory store holds the complete result only once `status` is `completed`.

    See the [Dreams guide](https://platform.claude.com/docs/en/managed-agents/dreams?sdk=http#use-the-output) for how to review and use the result.

    - `type: "memory_store"`

    - `memory_store_id: string`

      The ID of the memory store that the dream writes its result to (`memstore_...`).

      With `output_behavior` set to `create_new`, this is a new memory store. With `update_existing`, it is the input memory store.

  - `session_id: string or null`

    The ID of the session that runs the dream (`sesn_...`), or `null` if that session hasn't started.

    Stream that session's events to follow what the dream reads and writes.

    See the [Dreams guide](https://platform.claude.com/docs/en/managed-agents/dreams?sdk=http#watch-the-pipeline-run) for how to watch a running dream.

  - `status: BetaDreamStatus`

    Where a dream is in its lifecycle.

    `completed`, `failed`, and `canceled` are final: once a dream has one of these statuses, its status doesn't change again.

    See the [Dreams guide](https://platform.claude.com/docs/en/managed-agents/dreams?sdk=http#lifecycle) for what each status means.

    - `"pending"`

      The dream is waiting to start and hasn't read its inputs yet.

      `outputs` is empty and every `usage` count is zero.

    - `"running"`

      The dream is reading its inputs and writing its result.

      `usage` updates while the dream has this status.

    - `"completed"`

      The dream finished and its output memory store holds the complete result.

    - `"failed"`

      The dream stopped with an error, which `error` describes.

      If `outputs` references a memory store, that memory store keeps what the dream wrote before it stopped.

    - `"canceled"`

      A cancel request stopped the dream before it reached `completed` or `failed`.

      If `outputs` references a memory store, that memory store keeps what the dream wrote. `usage` can keep changing after the cancel.

  - `usage: BetaDreamUsage`

    The dream's token counts, which stop changing once its `status` is `completed` or `failed`. After a cancel, they can keep changing.

    - `cache_creation_input_tokens: number`

      The dream's input tokens that were written to the prompt cache, for both the 5-minute and 1-hour cache durations.

      format: int32

    - `cache_read_input_tokens: number`

      The dream's input tokens that were read from the prompt cache.

      format: int32

    - `input_tokens: number`

      The dream's input tokens that weren't read from or written to the prompt cache.

      format: int32

    - `output_tokens: number`

      The tokens that the model generated for the dream.

      format: int32

- `next_page: string or null`

  The cursor for the next page, or `null` if this is the last page.

  Pass it as `page` to get the next page.

### Example

```bash
curl https://api.anthropic.com/v1/dreams \
    -H 'anthropic-version: 2026-10-21' \
    -H 'anthropic-beta: dreaming-2026-04-21' \
    -H "Authorization: Bearer $ANTHROPIC_API_KEY"
```

#### Response (200)

```json
{
  "data": [
    {
      "id": "id",
      "archived_at": "2019-12-27T18:11:19.117Z",
      "created_at": "2019-12-27T18:11:19.117Z",
      "ended_at": "2019-12-27T18:11:19.117Z",
      "error": {
        "message": "message",
        "type": "type"
      },
      "inputs": [
        {
          "memory_store_id": "x",
          "type": "memory_store"
        }
      ],
      "instructions": "instructions",
      "model": {
        "id": "x",
        "speed": "standard"
      },
      "output_behavior": {
        "type": "create_new"
      },
      "outputs": [
        {
          "memory_store_id": "memory_store_id",
          "type": "memory_store"
        }
      ],
      "session_id": "session_id",
      "status": "pending",
      "type": "dream",
      "usage": {
        "cache_creation_input_tokens": 0,
        "cache_read_input_tokens": 0,
        "input_tokens": 0,
        "output_tokens": 0
      }
    }
  ],
  "next_page": "next_page"
}
```

### Example (Claude Platform on AWS)

```bash
curl https://aws-external-anthropic.$AWS_REGION.api.aws/v1/dreams \
    -H 'anthropic-version: 2026-10-21' \
    -H 'anthropic-beta: dreaming-2026-04-21' \
    --aws-sigv4 "aws:amz:$AWS_REGION:aws-external-anthropic" \
    --user "$AWS_ACCESS_KEY_ID:$AWS_SECRET_ACCESS_KEY" \
    -H "x-amz-security-token: $AWS_SESSION_TOKEN" \
    -H "anthropic-workspace-id: $ANTHROPIC_AWS_WORKSPACE_ID"
```

### Example (Google Cloud, Anthropic managed)

```bash
curl https://claude.googleapis.com/v1/projects/$ANTHROPIC_GOOGLE_CLOUD_PROJECT/locations/global/workspaces/$ANTHROPIC_GOOGLE_CLOUD_WORKSPACE_ID/invoke/v1/dreams \
    -H 'anthropic-version: 2026-10-21' \
    -H 'anthropic-beta: dreaming-2026-04-21' \
    -H "Authorization: Bearer $(gcloud auth application-default print-access-token)"
```

## Get a Dream

**GET** `/v1/dreams/{dream_id}`

Get a dream by ID to check its status, output memory store, and token usage.

Archived dreams are returned too.

See the [Dreams guide](https://platform.claude.com/docs/en/managed-agents/dreams?sdk=http#track-progress) for how to poll a dream and what each status means.

### Path parameters

- `dream_id: string`

  The ID of the dream to get (`drm_...`).

### Headers

- `"anthropic-version": optional string`

  The version of the Claude API you want to use.

  Read more about versioning and our version history [here](https://platform.claude.com/docs/en/api/versioning?sdk=http).

- `"anthropic-beta": optional array of AnthropicBeta`

  This endpoint is in beta: requests must send `dreaming-2026-04-21` in this header.

  - `string`

  - `"computer-use-2024-10-22"`

  - `"computer-use-2025-01-24"`

  - `"output-128k-2025-02-19"`

  - `"mcp-client-2025-04-04"`

  - `"mcp-client-2025-11-20"`

  - `"dev-full-thinking-2025-05-14"`

  - `"interleaved-thinking-2025-05-14"`

  - `"code-execution-2025-05-22"`

  - `"context-1m-2025-08-07"`

  - `"context-management-2025-06-27"`

  - `"model-context-window-exceeded-2025-08-26"`

  - `"fast-mode-2026-02-01"`

  - `"output-300k-2026-03-24"`

  - `"user-profiles-2026-03-24"`

  - `"user-profiles-2026-08-18"`

  - `"user-profiles-2026-09-04"`

  - `"advisor-tool-2026-03-01"`

  - `"managed-agents-2026-04-01"`

  - `"dreaming-2026-04-21"`

  - `"thinking-token-count-2026-05-13"`

  - `"server-side-fallback-2026-06-01"`

  - `"server-side-fallback-2026-07-01"`

  - `"fallback-credit-2026-06-01"`

  - `"fallback-credit-2026-07-01"`

  - `"agent-memory-2026-07-22"`

  - `"mid-conversation-tool-changes-2026-07-01"`

  - `"compact-2026-01-12"`

  - `"computer-use-2025-11-24"`

  - `"mcp-tunnels-2026-06-22"`

  - `"structured-outputs-2025-11-13"`

  - `"task-budgets-2026-03-13"`

  - `"thinking-display-updates-2026-08-18"`

  - `"mid-conversation-output-config-2026-07-01"`

  - `"thinking-binding-controls-2026-08-01"`

  - `"mid-conversation-system-clear-at-2026-08-21"`

  - `"compact-2026-09-04"`

  - `"inline-tools-2026-09-15"`

  - `"mcp-client-2026-09-15"`

  - `"ce-plugins-2026-09-01"`

  - `"spend-limit-reads-2026-09-26"`

  - `"telemetry-destinations-2026-08-11"`

  - `"webhooks-2026-10-07"`

  - `"admin-user-sign-out-2026-10-08"`

  - `"message-threads-2026-08-12"`

  - `"analytics-usage-cost-2026-08-24"`

  - `"experimental-claude-tag-2026-10-21"`

  - `"admin-ip-allowlist-2026-10-22"`

  - `"ce-claude-code-managed-settings-2026-10-06"`

  - `"ce-connectors-2026-09-16"`

  - `"ce-project-tags-2026-10-09"`

  - `"efs-2026-10-01"`

  - `"google-managed-data-controls-2026-09-01"`

  - `"mcp-client-2026-11-21"`

  - `"platform-efs-attestation-2026-11-05"`

  - `"resumption-2026-10-08"`

  - `"thinking-display-titles-2026-12-01"`

  - `"user-profiles-billing-2026-10-01"`

- `"anthropic-workspace-id": optional string`

  Optional header to select the Workspace for this request. The value is a Workspace ID (for example, `wrkspc_011CZkZaBF1tNoB5wlCeusgy`).

  Only needed for credentials that can act on more than one Workspace. A credential that belongs to a specific Workspace may omit it; if sent, it must match that Workspace.

### Returns

- `BetaDream object`

  An asynchronous job that reads a memory store and past sessions, then writes a reorganized version of that memory store.

  By default the dream writes its result to a new memory store and doesn't change the input memory store. With `output_behavior` set to `update_existing`, it writes its result into the input memory store instead.

  The Dreams API is in research preview: the request and response shapes are volatile and may change without the deprecation period that applies to stable endpoints.

  See the [Dreams guide](https://platform.claude.com/docs/en/managed-agents/dreams?sdk=http#how-it-works) for what a dream reads and produces.

  - `type: "dream"`

  - `id: string`

    The unique ID of the dream (`drm_...`).

  - `archived_at: string or null`

    When the dream was archived, in RFC 3339, or `null` if it hasn't been archived.

    format: date-time

  - `created_at: string`

    When the dream was created, in RFC 3339.

    Lists of dreams are sorted by this time, newest first.

    format: date-time

  - `ended_at: string or null`

    When the dream reached `completed`, `failed`, or `canceled`, in RFC 3339, or `null` if it is still `pending` or `running`.

    format: date-time

  - `error: BetaDreamErrorObject or null`

    Why the dream failed, or `null` if `status` isn't `failed`.

    - `type: string`

      A code for why the dream failed, such as `timeout` or `internal_error`.

      The [Dreams guide](https://platform.claude.com/docs/en/managed-agents/dreams?sdk=http#errors) lists common error codes and when they occur.

    - `message: string`

      A human-readable explanation of why the dream failed.

  - `inputs: array of BetaDreamInput`

    The sources that the dream reads, from the request that created it.

    - `BetaDreamMemoryStoreInput object`

      The memory store that a dream reads, given as an entry in `inputs`.

      With `output_behavior` set to `update_existing`, the dream writes its result into this memory store. Otherwise the dream doesn't change it.

      - `type: "memory_store"`

      - `memory_store_id: string`

        The ID of the memory store for the dream to read (`memstore_...`).

        The memory store must be in the same workspace as the dream and must not be archived.

        minLength: 1

    - `BetaDreamSessionsInput object`

      The sessions that a dream reads, given as an entry in `inputs`.

      - `type: "sessions"`

      - `session_ids: array of string`

        The IDs of the sessions whose transcripts the dream reads (`sesn_...`).

        Give 1 to 100 IDs, with no duplicates. Each session must be in the same workspace as the dream. Responses list the IDs in sorted order.

  - `instructions: string or null`

    The guidance given when the dream was created, or `null` if none was given.

  - `model: BetaDreamModelConfig`

    The model that runs a dream, from the request that created it.

    The dream uses this model for all of its work. The response always gives the model as an object, even if the request gave only a model ID.

    - `id: string`

      The ID of the model that runs the dream, as given in the request that created it.

      minLength: 1, maxLength: 256

    - `speed: optional "standard" or "fast"`

      How fast the model generates output for the dream. Always `standard`.

      - `"standard"`

      - `"fast"`

  - `output_behavior: BetaOutputBehavior`

    Where the dream writes its result, as set in the request that created the dream. If that request left out `output_behavior`, the dream used the `create_new` behavior.

    - `BetaOutputBehaviorCreateNew object`

      Write the result to a new memory store that starts as a copy of the input memory store. This is the default.

      The new memory store is in the same workspace as the dream. The dream doesn't change the input memory store.

      - `type: "create_new"`

    - `BetaOutputBehaviorUpdateExisting object`

      Write the result into the input memory store instead of a new memory store.

      The credential must be allowed to write memory stores, or the request returns a 403 error. While another `update_existing` dream on the same memory store hasn't fully stopped, the request returns a 409 error.

      - `type: "update_existing"`

      - `memory_store_id: string`

        The ID of the memory store for the dream to write its result to (`memstore_...`). It must be the memory store in the `memory_store` entry of `inputs`.

        minLength: 1

  - `outputs: array of BetaDreamOutput`

    The memory store that holds the dream's result, as a one-item array, or an empty array until the dream records that memory store.

    The array is empty while the dream is `pending` and for a short time after it starts `running`. It can stay empty if the dream fails or is canceled before then. The memory store holds the complete result only once `status` is `completed`.

    See the [Dreams guide](https://platform.claude.com/docs/en/managed-agents/dreams?sdk=http#use-the-output) for how to review and use the result.

    - `type: "memory_store"`

    - `memory_store_id: string`

      The ID of the memory store that the dream writes its result to (`memstore_...`).

      With `output_behavior` set to `create_new`, this is a new memory store. With `update_existing`, it is the input memory store.

  - `session_id: string or null`

    The ID of the session that runs the dream (`sesn_...`), or `null` if that session hasn't started.

    Stream that session's events to follow what the dream reads and writes.

    See the [Dreams guide](https://platform.claude.com/docs/en/managed-agents/dreams?sdk=http#watch-the-pipeline-run) for how to watch a running dream.

  - `status: BetaDreamStatus`

    Where a dream is in its lifecycle.

    `completed`, `failed`, and `canceled` are final: once a dream has one of these statuses, its status doesn't change again.

    See the [Dreams guide](https://platform.claude.com/docs/en/managed-agents/dreams?sdk=http#lifecycle) for what each status means.

    - `"pending"`

      The dream is waiting to start and hasn't read its inputs yet.

      `outputs` is empty and every `usage` count is zero.

    - `"running"`

      The dream is reading its inputs and writing its result.

      `usage` updates while the dream has this status.

    - `"completed"`

      The dream finished and its output memory store holds the complete result.

    - `"failed"`

      The dream stopped with an error, which `error` describes.

      If `outputs` references a memory store, that memory store keeps what the dream wrote before it stopped.

    - `"canceled"`

      A cancel request stopped the dream before it reached `completed` or `failed`.

      If `outputs` references a memory store, that memory store keeps what the dream wrote. `usage` can keep changing after the cancel.

  - `usage: BetaDreamUsage`

    The dream's token counts, which stop changing once its `status` is `completed` or `failed`. After a cancel, they can keep changing.

    - `cache_creation_input_tokens: number`

      The dream's input tokens that were written to the prompt cache, for both the 5-minute and 1-hour cache durations.

      format: int32

    - `cache_read_input_tokens: number`

      The dream's input tokens that were read from the prompt cache.

      format: int32

    - `input_tokens: number`

      The dream's input tokens that weren't read from or written to the prompt cache.

      format: int32

    - `output_tokens: number`

      The tokens that the model generated for the dream.

      format: int32

### Example

```bash
curl https://api.anthropic.com/v1/dreams/$DREAM_ID \
    -H 'anthropic-version: 2026-10-21' \
    -H 'anthropic-beta: dreaming-2026-04-21' \
    -H "Authorization: Bearer $ANTHROPIC_API_KEY"
```

#### Response (200)

```json
{
  "id": "id",
  "archived_at": "2019-12-27T18:11:19.117Z",
  "created_at": "2019-12-27T18:11:19.117Z",
  "ended_at": "2019-12-27T18:11:19.117Z",
  "error": {
    "message": "message",
    "type": "type"
  },
  "inputs": [
    {
      "memory_store_id": "x",
      "type": "memory_store"
    }
  ],
  "instructions": "instructions",
  "model": {
    "id": "x",
    "speed": "standard"
  },
  "output_behavior": {
    "type": "create_new"
  },
  "outputs": [
    {
      "memory_store_id": "memory_store_id",
      "type": "memory_store"
    }
  ],
  "session_id": "session_id",
  "status": "pending",
  "type": "dream",
  "usage": {
    "cache_creation_input_tokens": 0,
    "cache_read_input_tokens": 0,
    "input_tokens": 0,
    "output_tokens": 0
  }
}
```

### Example (Claude Platform on AWS)

```bash
curl https://aws-external-anthropic.$AWS_REGION.api.aws/v1/dreams/$DREAM_ID \
    -H 'anthropic-version: 2026-10-21' \
    -H 'anthropic-beta: dreaming-2026-04-21' \
    --aws-sigv4 "aws:amz:$AWS_REGION:aws-external-anthropic" \
    --user "$AWS_ACCESS_KEY_ID:$AWS_SECRET_ACCESS_KEY" \
    -H "x-amz-security-token: $AWS_SESSION_TOKEN" \
    -H "anthropic-workspace-id: $ANTHROPIC_AWS_WORKSPACE_ID"
```

### Example (Google Cloud, Anthropic managed)

```bash
curl https://claude.googleapis.com/v1/projects/$ANTHROPIC_GOOGLE_CLOUD_PROJECT/locations/global/workspaces/$ANTHROPIC_GOOGLE_CLOUD_WORKSPACE_ID/invoke/v1/dreams/$DREAM_ID \
    -H 'anthropic-version: 2026-10-21' \
    -H 'anthropic-beta: dreaming-2026-04-21' \
    -H "Authorization: Bearer $(gcloud auth application-default print-access-token)"
```

## Cancel a Dream

**POST** `/v1/dreams/{dream_id}/cancel`

Stop a `pending` or `running` dream.

The response shows `status` as `canceled`, unless the dream reached `completed` or `failed` first. `usage` can keep changing after the response. Canceling a `canceled` dream returns it unchanged. Canceling a `completed` or `failed` dream returns a 400 error.

See the [Dreams guide](https://platform.claude.com/docs/en/managed-agents/dreams?sdk=http#cancel-a-dream) to learn more about canceling dreams.

### Path parameters

- `dream_id: string`

  The ID of the dream to cancel (`drm_...`).

### Headers

- `"anthropic-version": optional string`

  The version of the Claude API you want to use.

  Read more about versioning and our version history [here](https://platform.claude.com/docs/en/api/versioning?sdk=http).

- `"anthropic-beta": optional array of AnthropicBeta`

  This endpoint is in beta: requests must send `dreaming-2026-04-21` in this header.

  - `string`

  - `"computer-use-2024-10-22"`

  - `"computer-use-2025-01-24"`

  - `"output-128k-2025-02-19"`

  - `"mcp-client-2025-04-04"`

  - `"mcp-client-2025-11-20"`

  - `"dev-full-thinking-2025-05-14"`

  - `"interleaved-thinking-2025-05-14"`

  - `"code-execution-2025-05-22"`

  - `"context-1m-2025-08-07"`

  - `"context-management-2025-06-27"`

  - `"model-context-window-exceeded-2025-08-26"`

  - `"fast-mode-2026-02-01"`

  - `"output-300k-2026-03-24"`

  - `"user-profiles-2026-03-24"`

  - `"user-profiles-2026-08-18"`

  - `"user-profiles-2026-09-04"`

  - `"advisor-tool-2026-03-01"`

  - `"managed-agents-2026-04-01"`

  - `"dreaming-2026-04-21"`

  - `"thinking-token-count-2026-05-13"`

  - `"server-side-fallback-2026-06-01"`

  - `"server-side-fallback-2026-07-01"`

  - `"fallback-credit-2026-06-01"`

  - `"fallback-credit-2026-07-01"`

  - `"agent-memory-2026-07-22"`

  - `"mid-conversation-tool-changes-2026-07-01"`

  - `"compact-2026-01-12"`

  - `"computer-use-2025-11-24"`

  - `"mcp-tunnels-2026-06-22"`

  - `"structured-outputs-2025-11-13"`

  - `"task-budgets-2026-03-13"`

  - `"thinking-display-updates-2026-08-18"`

  - `"mid-conversation-output-config-2026-07-01"`

  - `"thinking-binding-controls-2026-08-01"`

  - `"mid-conversation-system-clear-at-2026-08-21"`

  - `"compact-2026-09-04"`

  - `"inline-tools-2026-09-15"`

  - `"mcp-client-2026-09-15"`

  - `"ce-plugins-2026-09-01"`

  - `"spend-limit-reads-2026-09-26"`

  - `"telemetry-destinations-2026-08-11"`

  - `"webhooks-2026-10-07"`

  - `"admin-user-sign-out-2026-10-08"`

  - `"message-threads-2026-08-12"`

  - `"analytics-usage-cost-2026-08-24"`

  - `"experimental-claude-tag-2026-10-21"`

  - `"admin-ip-allowlist-2026-10-22"`

  - `"ce-claude-code-managed-settings-2026-10-06"`

  - `"ce-connectors-2026-09-16"`

  - `"ce-project-tags-2026-10-09"`

  - `"efs-2026-10-01"`

  - `"google-managed-data-controls-2026-09-01"`

  - `"mcp-client-2026-11-21"`

  - `"platform-efs-attestation-2026-11-05"`

  - `"resumption-2026-10-08"`

  - `"thinking-display-titles-2026-12-01"`

  - `"user-profiles-billing-2026-10-01"`

- `"anthropic-workspace-id": optional string`

  Optional header to select the Workspace for this request. The value is a Workspace ID (for example, `wrkspc_011CZkZaBF1tNoB5wlCeusgy`).

  Only needed for credentials that can act on more than one Workspace. A credential that belongs to a specific Workspace may omit it; if sent, it must match that Workspace.

### Returns

- `BetaDream object`

  An asynchronous job that reads a memory store and past sessions, then writes a reorganized version of that memory store.

  By default the dream writes its result to a new memory store and doesn't change the input memory store. With `output_behavior` set to `update_existing`, it writes its result into the input memory store instead.

  The Dreams API is in research preview: the request and response shapes are volatile and may change without the deprecation period that applies to stable endpoints.

  See the [Dreams guide](https://platform.claude.com/docs/en/managed-agents/dreams?sdk=http#how-it-works) for what a dream reads and produces.

  - `type: "dream"`

  - `id: string`

    The unique ID of the dream (`drm_...`).

  - `archived_at: string or null`

    When the dream was archived, in RFC 3339, or `null` if it hasn't been archived.

    format: date-time

  - `created_at: string`

    When the dream was created, in RFC 3339.

    Lists of dreams are sorted by this time, newest first.

    format: date-time

  - `ended_at: string or null`

    When the dream reached `completed`, `failed`, or `canceled`, in RFC 3339, or `null` if it is still `pending` or `running`.

    format: date-time

  - `error: BetaDreamErrorObject or null`

    Why the dream failed, or `null` if `status` isn't `failed`.

    - `type: string`

      A code for why the dream failed, such as `timeout` or `internal_error`.

      The [Dreams guide](https://platform.claude.com/docs/en/managed-agents/dreams?sdk=http#errors) lists common error codes and when they occur.

    - `message: string`

      A human-readable explanation of why the dream failed.

  - `inputs: array of BetaDreamInput`

    The sources that the dream reads, from the request that created it.

    - `BetaDreamMemoryStoreInput object`

      The memory store that a dream reads, given as an entry in `inputs`.

      With `output_behavior` set to `update_existing`, the dream writes its result into this memory store. Otherwise the dream doesn't change it.

      - `type: "memory_store"`

      - `memory_store_id: string`

        The ID of the memory store for the dream to read (`memstore_...`).

        The memory store must be in the same workspace as the dream and must not be archived.

        minLength: 1

    - `BetaDreamSessionsInput object`

      The sessions that a dream reads, given as an entry in `inputs`.

      - `type: "sessions"`

      - `session_ids: array of string`

        The IDs of the sessions whose transcripts the dream reads (`sesn_...`).

        Give 1 to 100 IDs, with no duplicates. Each session must be in the same workspace as the dream. Responses list the IDs in sorted order.

  - `instructions: string or null`

    The guidance given when the dream was created, or `null` if none was given.

  - `model: BetaDreamModelConfig`

    The model that runs a dream, from the request that created it.

    The dream uses this model for all of its work. The response always gives the model as an object, even if the request gave only a model ID.

    - `id: string`

      The ID of the model that runs the dream, as given in the request that created it.

      minLength: 1, maxLength: 256

    - `speed: optional "standard" or "fast"`

      How fast the model generates output for the dream. Always `standard`.

      - `"standard"`

      - `"fast"`

  - `output_behavior: BetaOutputBehavior`

    Where the dream writes its result, as set in the request that created the dream. If that request left out `output_behavior`, the dream used the `create_new` behavior.

    - `BetaOutputBehaviorCreateNew object`

      Write the result to a new memory store that starts as a copy of the input memory store. This is the default.

      The new memory store is in the same workspace as the dream. The dream doesn't change the input memory store.

      - `type: "create_new"`

    - `BetaOutputBehaviorUpdateExisting object`

      Write the result into the input memory store instead of a new memory store.

      The credential must be allowed to write memory stores, or the request returns a 403 error. While another `update_existing` dream on the same memory store hasn't fully stopped, the request returns a 409 error.

      - `type: "update_existing"`

      - `memory_store_id: string`

        The ID of the memory store for the dream to write its result to (`memstore_...`). It must be the memory store in the `memory_store` entry of `inputs`.

        minLength: 1

  - `outputs: array of BetaDreamOutput`

    The memory store that holds the dream's result, as a one-item array, or an empty array until the dream records that memory store.

    The array is empty while the dream is `pending` and for a short time after it starts `running`. It can stay empty if the dream fails or is canceled before then. The memory store holds the complete result only once `status` is `completed`.

    See the [Dreams guide](https://platform.claude.com/docs/en/managed-agents/dreams?sdk=http#use-the-output) for how to review and use the result.

    - `type: "memory_store"`

    - `memory_store_id: string`

      The ID of the memory store that the dream writes its result to (`memstore_...`).

      With `output_behavior` set to `create_new`, this is a new memory store. With `update_existing`, it is the input memory store.

  - `session_id: string or null`

    The ID of the session that runs the dream (`sesn_...`), or `null` if that session hasn't started.

    Stream that session's events to follow what the dream reads and writes.

    See the [Dreams guide](https://platform.claude.com/docs/en/managed-agents/dreams?sdk=http#watch-the-pipeline-run) for how to watch a running dream.

  - `status: BetaDreamStatus`

    Where a dream is in its lifecycle.

    `completed`, `failed`, and `canceled` are final: once a dream has one of these statuses, its status doesn't change again.

    See the [Dreams guide](https://platform.claude.com/docs/en/managed-agents/dreams?sdk=http#lifecycle) for what each status means.

    - `"pending"`

      The dream is waiting to start and hasn't read its inputs yet.

      `outputs` is empty and every `usage` count is zero.

    - `"running"`

      The dream is reading its inputs and writing its result.

      `usage` updates while the dream has this status.

    - `"completed"`

      The dream finished and its output memory store holds the complete result.

    - `"failed"`

      The dream stopped with an error, which `error` describes.

      If `outputs` references a memory store, that memory store keeps what the dream wrote before it stopped.

    - `"canceled"`

      A cancel request stopped the dream before it reached `completed` or `failed`.

      If `outputs` references a memory store, that memory store keeps what the dream wrote. `usage` can keep changing after the cancel.

  - `usage: BetaDreamUsage`

    The dream's token counts, which stop changing once its `status` is `completed` or `failed`. After a cancel, they can keep changing.

    - `cache_creation_input_tokens: number`

      The dream's input tokens that were written to the prompt cache, for both the 5-minute and 1-hour cache durations.

      format: int32

    - `cache_read_input_tokens: number`

      The dream's input tokens that were read from the prompt cache.

      format: int32

    - `input_tokens: number`

      The dream's input tokens that weren't read from or written to the prompt cache.

      format: int32

    - `output_tokens: number`

      The tokens that the model generated for the dream.

      format: int32

### Example

```bash
curl https://api.anthropic.com/v1/dreams/$DREAM_ID/cancel \
    -X POST \
    -H 'Content-Length: 0' \
    -H 'anthropic-version: 2026-10-21' \
    -H 'anthropic-beta: dreaming-2026-04-21' \
    -H "Authorization: Bearer $ANTHROPIC_API_KEY"
```

#### Response (200)

```json
{
  "id": "id",
  "archived_at": "2019-12-27T18:11:19.117Z",
  "created_at": "2019-12-27T18:11:19.117Z",
  "ended_at": "2019-12-27T18:11:19.117Z",
  "error": {
    "message": "message",
    "type": "type"
  },
  "inputs": [
    {
      "memory_store_id": "x",
      "type": "memory_store"
    }
  ],
  "instructions": "instructions",
  "model": {
    "id": "x",
    "speed": "standard"
  },
  "output_behavior": {
    "type": "create_new"
  },
  "outputs": [
    {
      "memory_store_id": "memory_store_id",
      "type": "memory_store"
    }
  ],
  "session_id": "session_id",
  "status": "pending",
  "type": "dream",
  "usage": {
    "cache_creation_input_tokens": 0,
    "cache_read_input_tokens": 0,
    "input_tokens": 0,
    "output_tokens": 0
  }
}
```

### Example (Claude Platform on AWS)

```bash
curl https://aws-external-anthropic.$AWS_REGION.api.aws/v1/dreams/$DREAM_ID/cancel \
    -X POST \
    -H 'anthropic-version: 2026-10-21' \
    -H 'anthropic-beta: dreaming-2026-04-21' \
    --aws-sigv4 "aws:amz:$AWS_REGION:aws-external-anthropic" \
    --user "$AWS_ACCESS_KEY_ID:$AWS_SECRET_ACCESS_KEY" \
    -H "x-amz-security-token: $AWS_SESSION_TOKEN" \
    -H "anthropic-workspace-id: $ANTHROPIC_AWS_WORKSPACE_ID"
```

### Example (Google Cloud, Anthropic managed)

```bash
curl https://claude.googleapis.com/v1/projects/$ANTHROPIC_GOOGLE_CLOUD_PROJECT/locations/global/workspaces/$ANTHROPIC_GOOGLE_CLOUD_WORKSPACE_ID/invoke/v1/dreams/$DREAM_ID/cancel \
    -X POST \
    -H 'Content-Length: 0' \
    -H 'anthropic-version: 2026-10-21' \
    -H 'anthropic-beta: dreaming-2026-04-21' \
    -H "Authorization: Bearer $(gcloud auth application-default print-access-token)"
```

## Archive a Dream

**POST** `/v1/dreams/{dream_id}/archive`

Hide a `completed`, `failed`, or `canceled` dream from the default list of dreams.

Archiving a `pending` or `running` dream returns a 400 error, so cancel it first. Archiving an archived dream returns it unchanged. An archived dream can still be fetched by ID. Archiving can't be undone.

See the [Dreams guide](https://platform.claude.com/docs/en/managed-agents/dreams?sdk=http#archive-a-dream) to learn more about archiving dreams.

### Path parameters

- `dream_id: string`

  The ID of the dream to archive (`drm_...`).

### Headers

- `"anthropic-version": optional string`

  The version of the Claude API you want to use.

  Read more about versioning and our version history [here](https://platform.claude.com/docs/en/api/versioning?sdk=http).

- `"anthropic-beta": optional array of AnthropicBeta`

  This endpoint is in beta: requests must send `dreaming-2026-04-21` in this header.

  - `string`

  - `"computer-use-2024-10-22"`

  - `"computer-use-2025-01-24"`

  - `"output-128k-2025-02-19"`

  - `"mcp-client-2025-04-04"`

  - `"mcp-client-2025-11-20"`

  - `"dev-full-thinking-2025-05-14"`

  - `"interleaved-thinking-2025-05-14"`

  - `"code-execution-2025-05-22"`

  - `"context-1m-2025-08-07"`

  - `"context-management-2025-06-27"`

  - `"model-context-window-exceeded-2025-08-26"`

  - `"fast-mode-2026-02-01"`

  - `"output-300k-2026-03-24"`

  - `"user-profiles-2026-03-24"`

  - `"user-profiles-2026-08-18"`

  - `"user-profiles-2026-09-04"`

  - `"advisor-tool-2026-03-01"`

  - `"managed-agents-2026-04-01"`

  - `"dreaming-2026-04-21"`

  - `"thinking-token-count-2026-05-13"`

  - `"server-side-fallback-2026-06-01"`

  - `"server-side-fallback-2026-07-01"`

  - `"fallback-credit-2026-06-01"`

  - `"fallback-credit-2026-07-01"`

  - `"agent-memory-2026-07-22"`

  - `"mid-conversation-tool-changes-2026-07-01"`

  - `"compact-2026-01-12"`

  - `"computer-use-2025-11-24"`

  - `"mcp-tunnels-2026-06-22"`

  - `"structured-outputs-2025-11-13"`

  - `"task-budgets-2026-03-13"`

  - `"thinking-display-updates-2026-08-18"`

  - `"mid-conversation-output-config-2026-07-01"`

  - `"thinking-binding-controls-2026-08-01"`

  - `"mid-conversation-system-clear-at-2026-08-21"`

  - `"compact-2026-09-04"`

  - `"inline-tools-2026-09-15"`

  - `"mcp-client-2026-09-15"`

  - `"ce-plugins-2026-09-01"`

  - `"spend-limit-reads-2026-09-26"`

  - `"telemetry-destinations-2026-08-11"`

  - `"webhooks-2026-10-07"`

  - `"admin-user-sign-out-2026-10-08"`

  - `"message-threads-2026-08-12"`

  - `"analytics-usage-cost-2026-08-24"`

  - `"experimental-claude-tag-2026-10-21"`

  - `"admin-ip-allowlist-2026-10-22"`

  - `"ce-claude-code-managed-settings-2026-10-06"`

  - `"ce-connectors-2026-09-16"`

  - `"ce-project-tags-2026-10-09"`

  - `"efs-2026-10-01"`

  - `"google-managed-data-controls-2026-09-01"`

  - `"mcp-client-2026-11-21"`

  - `"platform-efs-attestation-2026-11-05"`

  - `"resumption-2026-10-08"`

  - `"thinking-display-titles-2026-12-01"`

  - `"user-profiles-billing-2026-10-01"`

- `"anthropic-workspace-id": optional string`

  Optional header to select the Workspace for this request. The value is a Workspace ID (for example, `wrkspc_011CZkZaBF1tNoB5wlCeusgy`).

  Only needed for credentials that can act on more than one Workspace. A credential that belongs to a specific Workspace may omit it; if sent, it must match that Workspace.

### Returns

- `BetaDream object`

  An asynchronous job that reads a memory store and past sessions, then writes a reorganized version of that memory store.

  By default the dream writes its result to a new memory store and doesn't change the input memory store. With `output_behavior` set to `update_existing`, it writes its result into the input memory store instead.

  The Dreams API is in research preview: the request and response shapes are volatile and may change without the deprecation period that applies to stable endpoints.

  See the [Dreams guide](https://platform.claude.com/docs/en/managed-agents/dreams?sdk=http#how-it-works) for what a dream reads and produces.

  - `type: "dream"`

  - `id: string`

    The unique ID of the dream (`drm_...`).

  - `archived_at: string or null`

    When the dream was archived, in RFC 3339, or `null` if it hasn't been archived.

    format: date-time

  - `created_at: string`

    When the dream was created, in RFC 3339.

    Lists of dreams are sorted by this time, newest first.

    format: date-time

  - `ended_at: string or null`

    When the dream reached `completed`, `failed`, or `canceled`, in RFC 3339, or `null` if it is still `pending` or `running`.

    format: date-time

  - `error: BetaDreamErrorObject or null`

    Why the dream failed, or `null` if `status` isn't `failed`.

    - `type: string`

      A code for why the dream failed, such as `timeout` or `internal_error`.

      The [Dreams guide](https://platform.claude.com/docs/en/managed-agents/dreams?sdk=http#errors) lists common error codes and when they occur.

    - `message: string`

      A human-readable explanation of why the dream failed.

  - `inputs: array of BetaDreamInput`

    The sources that the dream reads, from the request that created it.

    - `BetaDreamMemoryStoreInput object`

      The memory store that a dream reads, given as an entry in `inputs`.

      With `output_behavior` set to `update_existing`, the dream writes its result into this memory store. Otherwise the dream doesn't change it.

      - `type: "memory_store"`

      - `memory_store_id: string`

        The ID of the memory store for the dream to read (`memstore_...`).

        The memory store must be in the same workspace as the dream and must not be archived.

        minLength: 1

    - `BetaDreamSessionsInput object`

      The sessions that a dream reads, given as an entry in `inputs`.

      - `type: "sessions"`

      - `session_ids: array of string`

        The IDs of the sessions whose transcripts the dream reads (`sesn_...`).

        Give 1 to 100 IDs, with no duplicates. Each session must be in the same workspace as the dream. Responses list the IDs in sorted order.

  - `instructions: string or null`

    The guidance given when the dream was created, or `null` if none was given.

  - `model: BetaDreamModelConfig`

    The model that runs a dream, from the request that created it.

    The dream uses this model for all of its work. The response always gives the model as an object, even if the request gave only a model ID.

    - `id: string`

      The ID of the model that runs the dream, as given in the request that created it.

      minLength: 1, maxLength: 256

    - `speed: optional "standard" or "fast"`

      How fast the model generates output for the dream. Always `standard`.

      - `"standard"`

      - `"fast"`

  - `output_behavior: BetaOutputBehavior`

    Where the dream writes its result, as set in the request that created the dream. If that request left out `output_behavior`, the dream used the `create_new` behavior.

    - `BetaOutputBehaviorCreateNew object`

      Write the result to a new memory store that starts as a copy of the input memory store. This is the default.

      The new memory store is in the same workspace as the dream. The dream doesn't change the input memory store.

      - `type: "create_new"`

    - `BetaOutputBehaviorUpdateExisting object`

      Write the result into the input memory store instead of a new memory store.

      The credential must be allowed to write memory stores, or the request returns a 403 error. While another `update_existing` dream on the same memory store hasn't fully stopped, the request returns a 409 error.

      - `type: "update_existing"`

      - `memory_store_id: string`

        The ID of the memory store for the dream to write its result to (`memstore_...`). It must be the memory store in the `memory_store` entry of `inputs`.

        minLength: 1

  - `outputs: array of BetaDreamOutput`

    The memory store that holds the dream's result, as a one-item array, or an empty array until the dream records that memory store.

    The array is empty while the dream is `pending` and for a short time after it starts `running`. It can stay empty if the dream fails or is canceled before then. The memory store holds the complete result only once `status` is `completed`.

    See the [Dreams guide](https://platform.claude.com/docs/en/managed-agents/dreams?sdk=http#use-the-output) for how to review and use the result.

    - `type: "memory_store"`

    - `memory_store_id: string`

      The ID of the memory store that the dream writes its result to (`memstore_...`).

      With `output_behavior` set to `create_new`, this is a new memory store. With `update_existing`, it is the input memory store.

  - `session_id: string or null`

    The ID of the session that runs the dream (`sesn_...`), or `null` if that session hasn't started.

    Stream that session's events to follow what the dream reads and writes.

    See the [Dreams guide](https://platform.claude.com/docs/en/managed-agents/dreams?sdk=http#watch-the-pipeline-run) for how to watch a running dream.

  - `status: BetaDreamStatus`

    Where a dream is in its lifecycle.

    `completed`, `failed`, and `canceled` are final: once a dream has one of these statuses, its status doesn't change again.

    See the [Dreams guide](https://platform.claude.com/docs/en/managed-agents/dreams?sdk=http#lifecycle) for what each status means.

    - `"pending"`

      The dream is waiting to start and hasn't read its inputs yet.

      `outputs` is empty and every `usage` count is zero.

    - `"running"`

      The dream is reading its inputs and writing its result.

      `usage` updates while the dream has this status.

    - `"completed"`

      The dream finished and its output memory store holds the complete result.

    - `"failed"`

      The dream stopped with an error, which `error` describes.

      If `outputs` references a memory store, that memory store keeps what the dream wrote before it stopped.

    - `"canceled"`

      A cancel request stopped the dream before it reached `completed` or `failed`.

      If `outputs` references a memory store, that memory store keeps what the dream wrote. `usage` can keep changing after the cancel.

  - `usage: BetaDreamUsage`

    The dream's token counts, which stop changing once its `status` is `completed` or `failed`. After a cancel, they can keep changing.

    - `cache_creation_input_tokens: number`

      The dream's input tokens that were written to the prompt cache, for both the 5-minute and 1-hour cache durations.

      format: int32

    - `cache_read_input_tokens: number`

      The dream's input tokens that were read from the prompt cache.

      format: int32

    - `input_tokens: number`

      The dream's input tokens that weren't read from or written to the prompt cache.

      format: int32

    - `output_tokens: number`

      The tokens that the model generated for the dream.

      format: int32

### Example

```bash
curl https://api.anthropic.com/v1/dreams/$DREAM_ID/archive \
    -X POST \
    -H 'Content-Length: 0' \
    -H 'anthropic-version: 2026-10-21' \
    -H 'anthropic-beta: dreaming-2026-04-21' \
    -H "Authorization: Bearer $ANTHROPIC_API_KEY"
```

#### Response (200)

```json
{
  "id": "id",
  "archived_at": "2019-12-27T18:11:19.117Z",
  "created_at": "2019-12-27T18:11:19.117Z",
  "ended_at": "2019-12-27T18:11:19.117Z",
  "error": {
    "message": "message",
    "type": "type"
  },
  "inputs": [
    {
      "memory_store_id": "x",
      "type": "memory_store"
    }
  ],
  "instructions": "instructions",
  "model": {
    "id": "x",
    "speed": "standard"
  },
  "output_behavior": {
    "type": "create_new"
  },
  "outputs": [
    {
      "memory_store_id": "memory_store_id",
      "type": "memory_store"
    }
  ],
  "session_id": "session_id",
  "status": "pending",
  "type": "dream",
  "usage": {
    "cache_creation_input_tokens": 0,
    "cache_read_input_tokens": 0,
    "input_tokens": 0,
    "output_tokens": 0
  }
}
```

### Example (Claude Platform on AWS)

```bash
curl https://aws-external-anthropic.$AWS_REGION.api.aws/v1/dreams/$DREAM_ID/archive \
    -X POST \
    -H 'anthropic-version: 2026-10-21' \
    -H 'anthropic-beta: dreaming-2026-04-21' \
    --aws-sigv4 "aws:amz:$AWS_REGION:aws-external-anthropic" \
    --user "$AWS_ACCESS_KEY_ID:$AWS_SECRET_ACCESS_KEY" \
    -H "x-amz-security-token: $AWS_SESSION_TOKEN" \
    -H "anthropic-workspace-id: $ANTHROPIC_AWS_WORKSPACE_ID"
```

### Example (Google Cloud, Anthropic managed)

```bash
curl https://claude.googleapis.com/v1/projects/$ANTHROPIC_GOOGLE_CLOUD_PROJECT/locations/global/workspaces/$ANTHROPIC_GOOGLE_CLOUD_WORKSPACE_ID/invoke/v1/dreams/$DREAM_ID/archive \
    -X POST \
    -H 'Content-Length: 0' \
    -H 'anthropic-version: 2026-10-21' \
    -H 'anthropic-beta: dreaming-2026-04-21' \
    -H "Authorization: Bearer $(gcloud auth application-default print-access-token)"
```

## Domain types

### Beta Dream

- `BetaDream object`

  An asynchronous job that reads a memory store and past sessions, then writes a reorganized version of that memory store.

  By default the dream writes its result to a new memory store and doesn't change the input memory store. With `output_behavior` set to `update_existing`, it writes its result into the input memory store instead.

  The Dreams API is in research preview: the request and response shapes are volatile and may change without the deprecation period that applies to stable endpoints.

  See the [Dreams guide](https://platform.claude.com/docs/en/managed-agents/dreams?sdk=http#how-it-works) for what a dream reads and produces.

  - `type: "dream"`

  - `id: string`

    The unique ID of the dream (`drm_...`).

  - `archived_at: string or null`

    When the dream was archived, in RFC 3339, or `null` if it hasn't been archived.

    format: date-time

  - `created_at: string`

    When the dream was created, in RFC 3339.

    Lists of dreams are sorted by this time, newest first.

    format: date-time

  - `ended_at: string or null`

    When the dream reached `completed`, `failed`, or `canceled`, in RFC 3339, or `null` if it is still `pending` or `running`.

    format: date-time

  - `error: BetaDreamErrorObject or null`

    Why the dream failed, or `null` if `status` isn't `failed`.

    - `type: string`

      A code for why the dream failed, such as `timeout` or `internal_error`.

      The [Dreams guide](https://platform.claude.com/docs/en/managed-agents/dreams?sdk=http#errors) lists common error codes and when they occur.

    - `message: string`

      A human-readable explanation of why the dream failed.

  - `inputs: array of BetaDreamInput`

    The sources that the dream reads, from the request that created it.

    - `BetaDreamMemoryStoreInput object`

      The memory store that a dream reads, given as an entry in `inputs`.

      With `output_behavior` set to `update_existing`, the dream writes its result into this memory store. Otherwise the dream doesn't change it.

      - `type: "memory_store"`

      - `memory_store_id: string`

        The ID of the memory store for the dream to read (`memstore_...`).

        The memory store must be in the same workspace as the dream and must not be archived.

        minLength: 1

    - `BetaDreamSessionsInput object`

      The sessions that a dream reads, given as an entry in `inputs`.

      - `type: "sessions"`

      - `session_ids: array of string`

        The IDs of the sessions whose transcripts the dream reads (`sesn_...`).

        Give 1 to 100 IDs, with no duplicates. Each session must be in the same workspace as the dream. Responses list the IDs in sorted order.

  - `instructions: string or null`

    The guidance given when the dream was created, or `null` if none was given.

  - `model: BetaDreamModelConfig`

    The model that runs a dream, from the request that created it.

    The dream uses this model for all of its work. The response always gives the model as an object, even if the request gave only a model ID.

    - `id: string`

      The ID of the model that runs the dream, as given in the request that created it.

      minLength: 1, maxLength: 256

    - `speed: optional "standard" or "fast"`

      How fast the model generates output for the dream. Always `standard`.

      - `"standard"`

      - `"fast"`

  - `output_behavior: BetaOutputBehavior`

    Where the dream writes its result, as set in the request that created the dream. If that request left out `output_behavior`, the dream used the `create_new` behavior.

    - `BetaOutputBehaviorCreateNew object`

      Write the result to a new memory store that starts as a copy of the input memory store. This is the default.

      The new memory store is in the same workspace as the dream. The dream doesn't change the input memory store.

      - `type: "create_new"`

    - `BetaOutputBehaviorUpdateExisting object`

      Write the result into the input memory store instead of a new memory store.

      The credential must be allowed to write memory stores, or the request returns a 403 error. While another `update_existing` dream on the same memory store hasn't fully stopped, the request returns a 409 error.

      - `type: "update_existing"`

      - `memory_store_id: string`

        The ID of the memory store for the dream to write its result to (`memstore_...`). It must be the memory store in the `memory_store` entry of `inputs`.

        minLength: 1

  - `outputs: array of BetaDreamOutput`

    The memory store that holds the dream's result, as a one-item array, or an empty array until the dream records that memory store.

    The array is empty while the dream is `pending` and for a short time after it starts `running`. It can stay empty if the dream fails or is canceled before then. The memory store holds the complete result only once `status` is `completed`.

    See the [Dreams guide](https://platform.claude.com/docs/en/managed-agents/dreams?sdk=http#use-the-output) for how to review and use the result.

    - `type: "memory_store"`

    - `memory_store_id: string`

      The ID of the memory store that the dream writes its result to (`memstore_...`).

      With `output_behavior` set to `create_new`, this is a new memory store. With `update_existing`, it is the input memory store.

  - `session_id: string or null`

    The ID of the session that runs the dream (`sesn_...`), or `null` if that session hasn't started.

    Stream that session's events to follow what the dream reads and writes.

    See the [Dreams guide](https://platform.claude.com/docs/en/managed-agents/dreams?sdk=http#watch-the-pipeline-run) for how to watch a running dream.

  - `status: BetaDreamStatus`

    Where a dream is in its lifecycle.

    `completed`, `failed`, and `canceled` are final: once a dream has one of these statuses, its status doesn't change again.

    See the [Dreams guide](https://platform.claude.com/docs/en/managed-agents/dreams?sdk=http#lifecycle) for what each status means.

    - `"pending"`

      The dream is waiting to start and hasn't read its inputs yet.

      `outputs` is empty and every `usage` count is zero.

    - `"running"`

      The dream is reading its inputs and writing its result.

      `usage` updates while the dream has this status.

    - `"completed"`

      The dream finished and its output memory store holds the complete result.

    - `"failed"`

      The dream stopped with an error, which `error` describes.

      If `outputs` references a memory store, that memory store keeps what the dream wrote before it stopped.

    - `"canceled"`

      A cancel request stopped the dream before it reached `completed` or `failed`.

      If `outputs` references a memory store, that memory store keeps what the dream wrote. `usage` can keep changing after the cancel.

  - `usage: BetaDreamUsage`

    The dream's token counts, which stop changing once its `status` is `completed` or `failed`. After a cancel, they can keep changing.

    - `cache_creation_input_tokens: number`

      The dream's input tokens that were written to the prompt cache, for both the 5-minute and 1-hour cache durations.

      format: int32

    - `cache_read_input_tokens: number`

      The dream's input tokens that were read from the prompt cache.

      format: int32

    - `input_tokens: number`

      The dream's input tokens that weren't read from or written to the prompt cache.

      format: int32

    - `output_tokens: number`

      The tokens that the model generated for the dream.

      format: int32

### Beta Dream Error Object

- `BetaDreamErrorObject object`

  Failure detail for a Dream whose `status` is `failed`.

  - `type: string`

    A code for why the dream failed, such as `timeout` or `internal_error`.

    The [Dreams guide](https://platform.claude.com/docs/en/managed-agents/dreams?sdk=http#errors) lists common error codes and when they occur.

  - `message: string`

    A human-readable explanation of why the dream failed.

### Beta Dream Input

- `BetaDreamInput = BetaDreamMemoryStoreInput or BetaDreamSessionsInput`

  A source that a dream reads, such as a memory store or a set of sessions.

  - `BetaDreamMemoryStoreInput object`

    The memory store that a dream reads, given as an entry in `inputs`.

    With `output_behavior` set to `update_existing`, the dream writes its result into this memory store. Otherwise the dream doesn't change it.

    - `type: "memory_store"`

    - `memory_store_id: string`

      The ID of the memory store for the dream to read (`memstore_...`).

      The memory store must be in the same workspace as the dream and must not be archived.

      minLength: 1

  - `BetaDreamSessionsInput object`

    The sessions that a dream reads, given as an entry in `inputs`.

    - `type: "sessions"`

    - `session_ids: array of string`

      The IDs of the sessions whose transcripts the dream reads (`sesn_...`).

      Give 1 to 100 IDs, with no duplicates. Each session must be in the same workspace as the dream. Responses list the IDs in sorted order.

### Beta Dream Memory Store Input

- `BetaDreamMemoryStoreInput object`

  The memory store that a dream reads, given as an entry in `inputs`.

  With `output_behavior` set to `update_existing`, the dream writes its result into this memory store. Otherwise the dream doesn't change it.

  - `type: "memory_store"`

  - `memory_store_id: string`

    The ID of the memory store for the dream to read (`memstore_...`).

    The memory store must be in the same workspace as the dream and must not be archived.

    minLength: 1

### Beta Dream Memory Store Output

- `BetaDreamMemoryStoreOutput object`

  The memory store that holds a dream's result, as an entry in `outputs`.

  - `type: "memory_store"`

  - `memory_store_id: string`

    The ID of the memory store that the dream writes its result to (`memstore_...`).

    With `output_behavior` set to `create_new`, this is a new memory store. With `update_existing`, it is the input memory store.

### Beta Dream Model Config

- `BetaDreamModelConfig object`

  The model that runs a dream, from the request that created it.

  The dream uses this model for all of its work. The response always gives the model as an object, even if the request gave only a model ID.

  - `id: string`

    The ID of the model that runs the dream, as given in the request that created it.

    minLength: 1, maxLength: 256

  - `speed: optional "standard" or "fast"`

    How fast the model generates output for the dream. Always `standard`.

    - `"standard"`

    - `"fast"`

### Beta Dream Model Config Param

- `BetaDreamModelConfigParam object`

  The object form of `model` in a request to create a dream.

  - `id: string`

    The ID of the model to run the dream with.

    The ID can be 1 to 256 characters long.

    The [Availability section of the Dreams guide](https://platform.claude.com/docs/en/managed-agents/dreams?sdk=http#feature-availability) lists the supported models.

    minLength: 1, maxLength: 256

  - `speed: optional "standard" or "fast" or null`

    How fast the model generates output for the dream. Defaults to `standard`.

    Dreams accept only `standard`.

    - `"standard"`

    - `"fast"`

### Beta Dream Output

- `BetaDreamOutput object`

  An entry in a dream's `outputs` that references the memory store holding its result.

  - `type: "memory_store"`

  - `memory_store_id: string`

    The ID of the memory store that the dream writes its result to (`memstore_...`).

    With `output_behavior` set to `create_new`, this is a new memory store. With `update_existing`, it is the input memory store.

### Beta Dream Sessions Input

- `BetaDreamSessionsInput object`

  The sessions that a dream reads, given as an entry in `inputs`.

  - `type: "sessions"`

  - `session_ids: array of string`

    The IDs of the sessions whose transcripts the dream reads (`sesn_...`).

    Give 1 to 100 IDs, with no duplicates. Each session must be in the same workspace as the dream. Responses list the IDs in sorted order.

### Beta Dream Status

- `BetaDreamStatus = "pending" or "running" or "completed" or 2 more`

  Where a dream is in its lifecycle.

  `completed`, `failed`, and `canceled` are final: once a dream has one of these statuses, its status doesn't change again.

  See the [Dreams guide](https://platform.claude.com/docs/en/managed-agents/dreams?sdk=http#lifecycle) for what each status means.

  - `"pending"`

    The dream is waiting to start and hasn't read its inputs yet.

    `outputs` is empty and every `usage` count is zero.

  - `"running"`

    The dream is reading its inputs and writing its result.

    `usage` updates while the dream has this status.

  - `"completed"`

    The dream finished and its output memory store holds the complete result.

  - `"failed"`

    The dream stopped with an error, which `error` describes.

    If `outputs` references a memory store, that memory store keeps what the dream wrote before it stopped.

  - `"canceled"`

    A cancel request stopped the dream before it reached `completed` or `failed`.

    If `outputs` references a memory store, that memory store keeps what the dream wrote. `usage` can keep changing after the cancel.

### Beta Dream Usage

- `BetaDreamUsage object`

  The tokens that a dream has used so far.

  The counts are zero while the dream is `pending` and update while it is `running`. They can keep changing after a cancel.

  See the [Dreams guide](https://platform.claude.com/docs/en/managed-agents/dreams?sdk=http#billing) for how dreams are billed. See the [prompt caching guide](https://platform.claude.com/docs/en/build-with-claude/prompt-caching?sdk=http#tracking-cache-performance) for how the input token counts add up.

  - `cache_creation_input_tokens: number`

    The dream's input tokens that were written to the prompt cache, for both the 5-minute and 1-hour cache durations.

    format: int32

  - `cache_read_input_tokens: number`

    The dream's input tokens that were read from the prompt cache.

    format: int32

  - `input_tokens: number`

    The dream's input tokens that weren't read from or written to the prompt cache.

    format: int32

  - `output_tokens: number`

    The tokens that the model generated for the dream.

    format: int32

### Beta Dreaming Error Object

- `BetaDreamingErrorObject = BetaInvalidRequestErrorObject or BetaAuthenticationErrorObject or BetaBillingErrorObject or 7 more`

  - `BetaInvalidRequestErrorObject object`

    - `type: "invalid_request_error"`

      The broad category of the error.

      default: invalid_request_error

    - `message: string`

      A human-readable explanation of the error. Its wording can change, so don't match on it.

      default: Invalid request

  - `BetaAuthenticationErrorObject object`

    - `type: "authentication_error"`

      The broad category of the error.

      default: authentication_error

    - `message: string`

      A human-readable explanation of the error. Its wording can change, so don't match on it.

      default: Authentication error

  - `BetaBillingErrorObject object`

    - `type: "billing_error"`

      The broad category of the error.

      default: billing_error

    - `message: string`

      A human-readable explanation of the error. Its wording can change, so don't match on it.

      default: Billing error

  - `BetaPermissionErrorObject object`

    - `type: "permission_error"`

      The broad category of the error.

      default: permission_error

    - `message: string`

      A human-readable explanation of the error. Its wording can change, so don't match on it.

      default: Permission denied

  - `BetaNotFoundErrorObject object`

    - `type: "not_found_error"`

      The broad category of the error.

      default: not_found_error

    - `message: string`

      A human-readable explanation of the error. Its wording can change, so don't match on it.

      default: Not found

  - `BetaRateLimitErrorObject object`

    - `type: "rate_limit_error"`

      The broad category of the error.

      default: rate_limit_error

    - `message: string`

      A human-readable explanation of the error. Its wording can change, so don't match on it.

      default: Rate limited

  - `BetaGatewayTimeoutErrorObject object`

    - `type: "timeout_error"`

      The broad category of the error.

      default: timeout_error

    - `message: string`

      A human-readable explanation of the error. Its wording can change, so don't match on it.

      default: Request timeout

  - `BetaAPIErrorObject object`

    - `type: "api_error"`

      The broad category of the error.

      default: api_error

    - `message: string`

      A human-readable explanation of the error. Its wording can change, so don't match on it.

      default: Internal server error

  - `BetaOverloadedErrorObject object`

    - `type: "overloaded_error"`

      The broad category of the error.

      default: overloaded_error

    - `message: string`

      A human-readable explanation of the error. Its wording can change, so don't match on it.

      default: Overloaded

  - `BetaTargetStoreHeldErrorObject object`

    Returned with status 409 when a request to create a dream sets `output_behavior` to `update_existing` and another dream that writes into the same memory store hasn't fully stopped.

    The other dream is `pending` or `running`, or it has just stopped and is still finishing its last writes. `message` gives the ID of the other dream when the server can identify it. If that dream has already reached `completed`, `failed`, or `canceled`, retry after a short wait. Otherwise, wait for the other dream to end or cancel it, then retry. The response sets the `x-should-retry` header to `false`.

    - `type: "conflict_error"`

    - `message: optional string`

### Beta Output Behavior

- `BetaOutputBehavior = BetaOutputBehaviorCreateNew or BetaOutputBehaviorUpdateExisting`

  Which memory store a dream writes its result to. Defaults to `create_new` when left out of a create request.

  - `BetaOutputBehaviorCreateNew object`

    Write the result to a new memory store that starts as a copy of the input memory store. This is the default.

    The new memory store is in the same workspace as the dream. The dream doesn't change the input memory store.

    - `type: "create_new"`

  - `BetaOutputBehaviorUpdateExisting object`

    Write the result into the input memory store instead of a new memory store.

    The credential must be allowed to write memory stores, or the request returns a 403 error. While another `update_existing` dream on the same memory store hasn't fully stopped, the request returns a 409 error.

    - `type: "update_existing"`

    - `memory_store_id: string`

      The ID of the memory store for the dream to write its result to (`memstore_...`). It must be the memory store in the `memory_store` entry of `inputs`.

      minLength: 1

### Beta Output Behavior Create New

- `BetaOutputBehaviorCreateNew object`

  Write the result to a new memory store that starts as a copy of the input memory store. This is the default.

  The new memory store is in the same workspace as the dream. The dream doesn't change the input memory store.

  - `type: "create_new"`

### Beta Output Behavior Update Existing

- `BetaOutputBehaviorUpdateExisting object`

  Write the result into the input memory store instead of a new memory store.

  The credential must be allowed to write memory stores, or the request returns a 403 error. While another `update_existing` dream on the same memory store hasn't fully stopped, the request returns a 409 error.

  - `type: "update_existing"`

  - `memory_store_id: string`

    The ID of the memory store for the dream to write its result to (`memstore_...`). It must be the memory store in the `memory_store` entry of `inputs`.

    minLength: 1

### Beta Target Store Held Error Object

- `BetaTargetStoreHeldErrorObject object`

  Returned with status 409 when a request to create a dream sets `output_behavior` to `update_existing` and another dream that writes into the same memory store hasn't fully stopped.

  The other dream is `pending` or `running`, or it has just stopped and is still finishing its last writes. `message` gives the ID of the other dream when the server can identify it. If that dream has already reached `completed`, `failed`, or `canceled`, retry after a short wait. Otherwise, wait for the other dream to end or cancel it, then retry. The response sets the `x-should-retry` header to `false`.

  - `type: "conflict_error"`

  - `message: optional string`