---
title: Effective
url: https://platform.claude.com/docs/en/api/beta/organization/spend_limits/effective
---

# Effective

## List Effective Spend Limits

**GET** `/v1/organizations/spend_limits/effective`

List each member's effective spend limit and period-to-date spend.

Returns one row per (member, period) the member resolves a spend limit
for, with the `source` scope the spend limit was inherited from.
Paginates by member, so a member's periods never split across pages.
Supported for Claude Enterprise organizations only, not for Claude Console
organizations.

### Query parameters

- `limit: optional number`

  Maximum number of members per page. A member's period rows never split across pages, so a page may carry more rows than this. Defaults to `20`.

  default: 20, minimum: 1, maximum: 1000

- `page: optional string`

  Opaque cursor from a previous response's `next_page` field.

- `"period[]": optional array of BetaSpendLimitPeriod`

  Restrict the report to these limit periods. Omit to return one row per period each member resolves a spend limit for.

  maxItems: 3

  - `"daily"`

  - `"monthly"`

  - `"weekly"`

- `"user_ids[]": optional array of string`

  Restrict the report to these members, by tagged user ID (`user_...`). At most 100 entries.

  maxItems: 100

### Headers

- `"anthropic-version": optional string`

  The version of the Claude API you want to use.

  Read more about versioning and our version history [here](https://platform.claude.com/docs/en/api/versioning?sdk=http).

### Returns

- `data: array of BetaSpendSummary`

  - `actor: BetaSpendLimitUserActor or BetaSpendLimitScopedAPIKeyActor`

    - `BetaSpendLimitUserActor object`

      A user within the organization. `name` and `email_address` are
      null when the underlying account is unavailable or has been deleted;
      `deleted` is true only for deleted accounts.

      - `type: "user_actor"`

        Actor type. Always `user_actor`.

        default: user_actor

      - `deleted: boolean`

        True only when the underlying account has been deleted.

        default: false

      - `email_address: string or null`

        The user's email address. Null when the account is unavailable or has been deleted.

      - `name: string or null`

        The user's current display name. Null when the account is unavailable, has been deleted, or has no name set.

      - `user_id: string`

        Tagged ID of the user.

    - `BetaSpendLimitScopedAPIKeyActor object`

      A scoped Admin API key acting on behalf of the organization.

      - `type: "scoped_api_key_actor"`

        default: scoped_api_key_actor

      - `scoped_api_key_id: string`

  - `amount: string or null`

    Effective limit amount as a non-negative integer decimal string in the minor unit of `currency` (cents for USD). `null` means no limit applies for this row's `period` — each period resolves independently, so another period may still cap this member.

  - `auto_raise: BetaSpendLimitAutoRaise or null`

    The `auto_raise` of the limit that `spend_limit_id` identifies: `null` unless `source` is the member's own per-user limit (type `user`) and that limit has an automatic raise.

    - `expires_at: string`

      RFC 3339 datetime at which the raise expires: the start of the limit's next period. The limit keeps the raised amount until Anthropic reverts it some time later, so this can be in the past.

      format: date-time

    - `reverts_to: BetaSpendLimitAutoRaiseRevertsTo`

      What the revert does: restore the member's earlier per-user amount, or remove this limit so an inherited one applies again.

      - `BetaSpendLimitAutoRaiseRevertsToAmount object`

        The member had a per-user limit before the raise. The revert restores
        this amount.

        - `type: "amount"`

          Always `amount` for this variant.

          default: amount

        - `amount: string`

          The per-user limit the member had before the raise, as a non-negative integer decimal string in the minor unit of the limit's `currency`.

      - `BetaSpendLimitAutoRaiseRevertsToInherited object`

        The member had no per-user limit for this period before the raise. The
        revert removes this limit, and any inherited limit applies again.

        - `type: "inherited"`

          Always `inherited` for this variant.

          default: inherited

    - `spend_limit_increase_request_id: string`

      Tagged ID (`slir_...`) of the spend-limit increase request whose automatic approval set this limit.

  - `currency: string`

    ISO 4217 code of the organization's billing currency; the unit for `amount` and `period_to_date_spend`.

  - `period: BetaSpendLimitPeriod`

    Period this row's effective limit and spend are reported for.

    - `"daily"`

    - `"monthly"`

    - `"weekly"`

  - `period_to_date_spend: string`

    The member's spend so far in the current period, as a non-negative decimal string in the minor unit of `currency` (cents for USD). May carry fractional minor units up to three decimal places (e.g. `"12050.5"`) — metered usage is not rounded to whole cents. Reads as `"0"` when the spend reading is temporarily unavailable.

  - `scope: BetaSpendLimitUserScope or BetaSpendLimitSeatTierScope or BetaSpendLimitRBACGroupScope or 4 more`

    - `BetaSpendLimitUserScope object`

      Scope selecting a single member of the organization.

      - `type: "user"`

        Scope type. Always `user` for this scope.

        default: user

      - `user_id: string`

        Tagged ID of the member the spend limit applies to.

    - `BetaSpendLimitSeatTierScope object`

      - `type: "seat_tier"`

        default: seat_tier

      - `seat_tier: string`

    - `BetaSpendLimitRBACGroupScope object`

      - `type: "rbac_group"`

        default: rbac_group

      - `rbac_group_id: string`

    - `BetaSpendLimitOrganizationServiceScope object`

      - `type: "organization_service"`

        default: organization_service

      - `service: string`

    - `BetaSpendLimitOrganizationScope object`

      - `type: "organization"`

        default: organization

    - `BetaSpendLimitWorkspaceScope object`

      Scope selecting one workspace of a Claude Console organization.

      - `type: "workspace"`

        Scope type. Always `workspace` for this scope.

        default: workspace

      - `workspace_id: string`

        Tagged ID of the workspace the spend limit applies to.

    - `BetaSpendLimitUsageTierScope object`

      Scope of the monthly spend cap Anthropic sets for a Claude Console
      organization from its usage tier, or a higher cap Anthropic granted the
      organization. Read-only; its `created_at` and `updated_at` are the
      organization's creation time, so `amount` can change while `updated_at` stays
      the same.

      - `type: "usage_tier"`

        Scope type. Always `usage_tier` for this scope.

        default: usage_tier

  - `source: BetaSpendLimitUserScope or BetaSpendLimitSeatTierScope or BetaSpendLimitRBACGroupScope or 4 more`

    - `BetaSpendLimitUserScope object`

      Scope selecting a single member of the organization.

    - `BetaSpendLimitSeatTierScope object`

    - `BetaSpendLimitRBACGroupScope object`

    - `BetaSpendLimitOrganizationServiceScope object`

    - `BetaSpendLimitOrganizationScope object`

    - `BetaSpendLimitWorkspaceScope object`

      Scope selecting one workspace of a Claude Console organization.

    - `BetaSpendLimitUsageTierScope object`

      Scope of the monthly spend cap Anthropic sets for a Claude Console
      organization from its usage tier, or a higher cap Anthropic granted the
      organization. Read-only; its `created_at` and `updated_at` are the
      organization's creation time, so `amount` can change while `updated_at` stays
      the same.

  - `spend_limit_id: string`

- `next_page: string or null`

### Errors

Any method can also return the general [HTTP errors](https://platform.claude.com/docs/en/api/errors?sdk=http).

Each code below is the value of `error.details.error_code` in the response body.

- `organization_type_not_supported` (HTTP status 400)

  The endpoint does not support the organization's type. Each endpoint's description says which organization types it supports.

### Example

```bash
curl https://api.anthropic.com/v1/organizations/spend_limits/effective \
    -H 'anthropic-version: 2026-10-21' \
    -H "Authorization: Bearer $ANTHROPIC_API_KEY"
```

#### Response (200)

```json
{
  "data": [
    {
      "actor": {
        "deleted": true,
        "email_address": "email_address",
        "name": "name",
        "type": "user_actor",
        "user_id": "user_01WxYzAbCdEfGhJkMnPqRsTu"
      },
      "amount": "50000",
      "auto_raise": {
        "expires_at": "2019-12-27T18:11:19.117Z",
        "reverts_to": {
          "amount": "50000",
          "type": "amount"
        },
        "spend_limit_increase_request_id": "spend_limit_increase_request_id"
      },
      "currency": "USD",
      "period": "daily",
      "period_to_date_spend": "12050.5",
      "scope": {
        "type": "user",
        "user_id": "user_01WxYzAbCdEfGhJkMnPqRsTu"
      },
      "source": {
        "type": "user",
        "user_id": "user_01WxYzAbCdEfGhJkMnPqRsTu"
      },
      "spend_limit_id": "spend_limit_id"
    }
  ],
  "next_page": "next_page"
}
```