---
title: Eligibility Lists
url: https://platform.claude.com/docs/en/api/beta/user_profiles/eligibility_lists
---

# Eligibility Lists

## List Eligibility Lists

**GET** `/v1/user_profiles/eligibility_lists`

List the versions of the eligibility list that `policy` names, newest first. To learn whether the newest version has changed from the one you hold, send `limit=1` and compare the `id`. Only platforms that Anthropic has approved for this can call it.

### Query parameters

- `policy: string`

  The policy attestation key that names the list. A value that names no list returns no versions.

- `limit: optional number`

  The maximum number of versions to return, from 1 to 1000. Defaults to 20.

  format: int32, maximum: 1000

- `page: optional string`

  The cursor for the page to return, taken from `next_page` in a previous response.

  Leave it out to get the first page.

### Headers

- `"anthropic-version": optional string`

  The version of the Claude API you want to use.

  Read more about versioning and our version history [here](https://platform.claude.com/docs/en/api/versioning?sdk=http).

- `"anthropic-beta": optional array of AnthropicBeta`

  This endpoint is in beta: requests must send `platform-efs-attestation-2026-11-05` in this header.

  - `string`

  - `"computer-use-2024-10-22"`

  - `"computer-use-2025-01-24"`

  - `"output-128k-2025-02-19"`

  - `"mcp-client-2025-04-04"`

  - `"mcp-client-2025-11-20"`

  - `"dev-full-thinking-2025-05-14"`

  - `"interleaved-thinking-2025-05-14"`

  - `"code-execution-2025-05-22"`

  - `"context-1m-2025-08-07"`

  - `"context-management-2025-06-27"`

  - `"model-context-window-exceeded-2025-08-26"`

  - `"fast-mode-2026-02-01"`

  - `"output-300k-2026-03-24"`

  - `"user-profiles-2026-03-24"`

  - `"user-profiles-2026-08-18"`

  - `"user-profiles-2026-09-04"`

  - `"advisor-tool-2026-03-01"`

  - `"managed-agents-2026-04-01"`

  - `"dreaming-2026-04-21"`

  - `"thinking-token-count-2026-05-13"`

  - `"server-side-fallback-2026-06-01"`

  - `"server-side-fallback-2026-07-01"`

  - `"fallback-credit-2026-06-01"`

  - `"fallback-credit-2026-07-01"`

  - `"agent-memory-2026-07-22"`

  - `"mid-conversation-tool-changes-2026-07-01"`

  - `"compact-2026-01-12"`

  - `"computer-use-2025-11-24"`

  - `"mcp-tunnels-2026-06-22"`

  - `"structured-outputs-2025-11-13"`

  - `"task-budgets-2026-03-13"`

  - `"thinking-display-updates-2026-08-18"`

  - `"mid-conversation-output-config-2026-07-01"`

  - `"thinking-binding-controls-2026-08-01"`

  - `"mid-conversation-system-clear-at-2026-08-21"`

  - `"compact-2026-09-04"`

  - `"inline-tools-2026-09-15"`

  - `"mcp-client-2026-09-15"`

  - `"ce-plugins-2026-09-01"`

  - `"spend-limit-reads-2026-09-26"`

  - `"telemetry-destinations-2026-08-11"`

  - `"webhooks-2026-10-07"`

  - `"admin-user-sign-out-2026-10-08"`

  - `"message-threads-2026-08-12"`

  - `"analytics-usage-cost-2026-08-24"`

  - `"experimental-claude-tag-2026-10-21"`

  - `"admin-ip-allowlist-2026-10-22"`

  - `"ce-claude-code-managed-settings-2026-10-06"`

  - `"ce-connectors-2026-09-16"`

  - `"ce-project-tags-2026-10-09"`

  - `"efs-2026-10-01"`

  - `"google-managed-data-controls-2026-09-01"`

  - `"mcp-client-2026-11-21"`

  - `"platform-efs-attestation-2026-11-05"`

  - `"resumption-2026-10-08"`

  - `"thinking-display-titles-2026-12-01"`

  - `"user-profiles-billing-2026-10-01"`

- `"anthropic-workspace-id": optional string`

  Optional header to select the Workspace for this request. The value is a Workspace ID (for example, `wrkspc_011CZkZaBF1tNoB5wlCeusgy`).

  Only needed for credentials that can act on more than one Workspace. A credential that belongs to a specific Workspace may omit it; if sent, it must match that Workspace.

### Returns

- `data: array of BetaEligibilityList`

  Versions on this page.

  - `type: "eligibility_list"`

    Object type. Always `eligibility_list`.

  - `id: string`

    Unique identifier for this version, prefixed `elst_`. Each version of a list has a new one.

  - `created_at: string`

    When Anthropic published this version, in RFC 3339 format.

    format: date-time

  - `file: BetaEligibilityListFile`

    The length and hash of this version's file, for checking a downloaded copy.

    - `sha256: string`

      The SHA-256 of the file's bytes, as 64 lowercase hexadecimal characters.

    - `size_bytes: number`

      The file's length in bytes.

      format: int32

  - `policy: string`

    The policy attestation key that names this version's list.

- `next_page: string or null`

  Cursor for the next page, or `null` when there are no more results.

### Errors

Any method can also return the general [HTTP errors](https://platform.claude.com/docs/en/api/errors?sdk=http).

Each code below is the value of `error.details.error_code` in the response body.

- `authorization_check_unavailable` (HTTP status 503)

  One of the organization's approvals from Anthropic could not be read right now, so nothing was done. Retry, after the `Retry-After` delay if the response gives one.

### Example

```bash
curl -G https://api.anthropic.com/v1/user_profiles/eligibility_lists \
    -H 'anthropic-version: 2026-10-21' \
    -H 'anthropic-beta: platform-efs-attestation-2026-11-05' \
    -H "Authorization: Bearer $ANTHROPIC_API_KEY" \
    -d 'policy=policy'
```

#### Response (200)

```json
{
  "data": [
    {
      "id": "elst_011CZkZEw1jJdr7oATSiWoB2",
      "created_at": "2026-11-20T17:00:00Z",
      "file": {
        "sha256": "9f86d081884c7d659a2feaa0c55ad015a3bf4f1b2b0b822cd15d6c15b0f00a08",
        "size_bytes": 5641440
      },
      "policy": "efs_edc_20261119",
      "type": "eligibility_list"
    }
  ],
  "next_page": "next_page"
}
```

### Example (Claude Platform on AWS)

```bash
curl -G https://aws-external-anthropic.$AWS_REGION.api.aws/v1/user_profiles/eligibility_lists \
    -H 'anthropic-version: 2026-10-21' \
    -H 'anthropic-beta: platform-efs-attestation-2026-11-05' \
    --aws-sigv4 "aws:amz:$AWS_REGION:aws-external-anthropic" \
    --user "$AWS_ACCESS_KEY_ID:$AWS_SECRET_ACCESS_KEY" \
    -H "x-amz-security-token: $AWS_SESSION_TOKEN" \
    -H "anthropic-workspace-id: $ANTHROPIC_AWS_WORKSPACE_ID" \
    -d 'policy=policy'
```

### Example (Google Cloud, Anthropic managed)

```bash
curl -G https://claude.googleapis.com/v1/projects/$ANTHROPIC_GOOGLE_CLOUD_PROJECT/locations/global/claudeOrganization/invoke/v1/user_profiles/eligibility_lists \
    -H 'anthropic-version: 2026-10-21' \
    -H 'anthropic-beta: platform-efs-attestation-2026-11-05' \
    -H "Authorization: Bearer $(gcloud auth application-default print-access-token)" \
    -d 'policy=policy'
```

## Get Eligibility List

**GET** `/v1/user_profiles/eligibility_lists/{eligibility_list_id}`

Read one version of an eligibility list. Only platforms that Anthropic has approved for this can call it.

### Path parameters

- `eligibility_list_id: string`

  The ID of the version to read (`elst_...`).

### Headers

- `"anthropic-version": optional string`

  The version of the Claude API you want to use.

  Read more about versioning and our version history [here](https://platform.claude.com/docs/en/api/versioning?sdk=http).

- `"anthropic-beta": optional array of AnthropicBeta`

  This endpoint is in beta: requests must send `platform-efs-attestation-2026-11-05` in this header.

  - `string`

  - `"computer-use-2024-10-22"`

  - `"computer-use-2025-01-24"`

  - `"output-128k-2025-02-19"`

  - `"mcp-client-2025-04-04"`

  - `"mcp-client-2025-11-20"`

  - `"dev-full-thinking-2025-05-14"`

  - `"interleaved-thinking-2025-05-14"`

  - `"code-execution-2025-05-22"`

  - `"context-1m-2025-08-07"`

  - `"context-management-2025-06-27"`

  - `"model-context-window-exceeded-2025-08-26"`

  - `"fast-mode-2026-02-01"`

  - `"output-300k-2026-03-24"`

  - `"user-profiles-2026-03-24"`

  - `"user-profiles-2026-08-18"`

  - `"user-profiles-2026-09-04"`

  - `"advisor-tool-2026-03-01"`

  - `"managed-agents-2026-04-01"`

  - `"dreaming-2026-04-21"`

  - `"thinking-token-count-2026-05-13"`

  - `"server-side-fallback-2026-06-01"`

  - `"server-side-fallback-2026-07-01"`

  - `"fallback-credit-2026-06-01"`

  - `"fallback-credit-2026-07-01"`

  - `"agent-memory-2026-07-22"`

  - `"mid-conversation-tool-changes-2026-07-01"`

  - `"compact-2026-01-12"`

  - `"computer-use-2025-11-24"`

  - `"mcp-tunnels-2026-06-22"`

  - `"structured-outputs-2025-11-13"`

  - `"task-budgets-2026-03-13"`

  - `"thinking-display-updates-2026-08-18"`

  - `"mid-conversation-output-config-2026-07-01"`

  - `"thinking-binding-controls-2026-08-01"`

  - `"mid-conversation-system-clear-at-2026-08-21"`

  - `"compact-2026-09-04"`

  - `"inline-tools-2026-09-15"`

  - `"mcp-client-2026-09-15"`

  - `"ce-plugins-2026-09-01"`

  - `"spend-limit-reads-2026-09-26"`

  - `"telemetry-destinations-2026-08-11"`

  - `"webhooks-2026-10-07"`

  - `"admin-user-sign-out-2026-10-08"`

  - `"message-threads-2026-08-12"`

  - `"analytics-usage-cost-2026-08-24"`

  - `"experimental-claude-tag-2026-10-21"`

  - `"admin-ip-allowlist-2026-10-22"`

  - `"ce-claude-code-managed-settings-2026-10-06"`

  - `"ce-connectors-2026-09-16"`

  - `"ce-project-tags-2026-10-09"`

  - `"efs-2026-10-01"`

  - `"google-managed-data-controls-2026-09-01"`

  - `"mcp-client-2026-11-21"`

  - `"platform-efs-attestation-2026-11-05"`

  - `"resumption-2026-10-08"`

  - `"thinking-display-titles-2026-12-01"`

  - `"user-profiles-billing-2026-10-01"`

- `"anthropic-workspace-id": optional string`

  Optional header to select the Workspace for this request. The value is a Workspace ID (for example, `wrkspc_011CZkZaBF1tNoB5wlCeusgy`).

  Only needed for credentials that can act on more than one Workspace. A credential that belongs to a specific Workspace may omit it; if sent, it must match that Workspace.

### Returns

- `BetaEligibilityList object`

  One version of an eligibility list: the organizations that Anthropic has determined meet the definition in one of its policies. Each version is complete, is one file, and never changes.

  - `type: "eligibility_list"`

    Object type. Always `eligibility_list`.

  - `id: string`

    Unique identifier for this version, prefixed `elst_`. Each version of a list has a new one.

  - `created_at: string`

    When Anthropic published this version, in RFC 3339 format.

    format: date-time

  - `file: BetaEligibilityListFile`

    The length and hash of this version's file, for checking a downloaded copy.

    - `sha256: string`

      The SHA-256 of the file's bytes, as 64 lowercase hexadecimal characters.

    - `size_bytes: number`

      The file's length in bytes.

      format: int32

  - `policy: string`

    The policy attestation key that names this version's list.

### Errors

Any method can also return the general [HTTP errors](https://platform.claude.com/docs/en/api/errors?sdk=http).

Each code below is the value of `error.details.error_code` in the response body.

- `eligibility_list_not_found` (HTTP status 404)

  No version of an eligibility list that the organization can read has this ID.

- `authorization_check_unavailable` (HTTP status 503)

  One of the organization's approvals from Anthropic could not be read right now, so nothing was done. Retry, after the `Retry-After` delay if the response gives one.

### Example

```bash
curl https://api.anthropic.com/v1/user_profiles/eligibility_lists/$ELIGIBILITY_LIST_ID \
    -H 'anthropic-version: 2026-10-21' \
    -H 'anthropic-beta: platform-efs-attestation-2026-11-05' \
    -H "Authorization: Bearer $ANTHROPIC_API_KEY"
```

#### Response (200)

```json
{
  "id": "elst_011CZkZEw1jJdr7oATSiWoB2",
  "created_at": "2026-11-20T17:00:00Z",
  "file": {
    "sha256": "9f86d081884c7d659a2feaa0c55ad015a3bf4f1b2b0b822cd15d6c15b0f00a08",
    "size_bytes": 5641440
  },
  "policy": "efs_edc_20261119",
  "type": "eligibility_list"
}
```

### Example (Claude Platform on AWS)

```bash
curl https://aws-external-anthropic.$AWS_REGION.api.aws/v1/user_profiles/eligibility_lists/$ELIGIBILITY_LIST_ID \
    -H 'anthropic-version: 2026-10-21' \
    -H 'anthropic-beta: platform-efs-attestation-2026-11-05' \
    --aws-sigv4 "aws:amz:$AWS_REGION:aws-external-anthropic" \
    --user "$AWS_ACCESS_KEY_ID:$AWS_SECRET_ACCESS_KEY" \
    -H "x-amz-security-token: $AWS_SESSION_TOKEN" \
    -H "anthropic-workspace-id: $ANTHROPIC_AWS_WORKSPACE_ID"
```

### Example (Google Cloud, Anthropic managed)

```bash
curl https://claude.googleapis.com/v1/projects/$ANTHROPIC_GOOGLE_CLOUD_PROJECT/locations/global/claudeOrganization/invoke/v1/user_profiles/eligibility_lists/$ELIGIBILITY_LIST_ID \
    -H 'anthropic-version: 2026-10-21' \
    -H 'anthropic-beta: platform-efs-attestation-2026-11-05' \
    -H "Authorization: Bearer $(gcloud auth application-default print-access-token)"
```

## Download Eligibility List

**GET** `/v1/user_profiles/eligibility_lists/{eligibility_list_id}/content`

Download the file of one version of an eligibility list. Compare the copy's length and SHA-256 with the version's `file.size_bytes` and `file.sha256`, and download again if either differs. Only platforms that Anthropic has approved for this can call it.

### Path parameters

- `eligibility_list_id: string`

  The ID of the version whose file to download (`elst_...`).

### Headers

- `"anthropic-version": optional string`

  The version of the Claude API you want to use.

  Read more about versioning and our version history [here](https://platform.claude.com/docs/en/api/versioning?sdk=http).

- `"anthropic-beta": optional array of AnthropicBeta`

  This endpoint is in beta: requests must send `platform-efs-attestation-2026-11-05` in this header.

  - `string`

  - `"computer-use-2024-10-22"`

  - `"computer-use-2025-01-24"`

  - `"output-128k-2025-02-19"`

  - `"mcp-client-2025-04-04"`

  - `"mcp-client-2025-11-20"`

  - `"dev-full-thinking-2025-05-14"`

  - `"interleaved-thinking-2025-05-14"`

  - `"code-execution-2025-05-22"`

  - `"context-1m-2025-08-07"`

  - `"context-management-2025-06-27"`

  - `"model-context-window-exceeded-2025-08-26"`

  - `"fast-mode-2026-02-01"`

  - `"output-300k-2026-03-24"`

  - `"user-profiles-2026-03-24"`

  - `"user-profiles-2026-08-18"`

  - `"user-profiles-2026-09-04"`

  - `"advisor-tool-2026-03-01"`

  - `"managed-agents-2026-04-01"`

  - `"dreaming-2026-04-21"`

  - `"thinking-token-count-2026-05-13"`

  - `"server-side-fallback-2026-06-01"`

  - `"server-side-fallback-2026-07-01"`

  - `"fallback-credit-2026-06-01"`

  - `"fallback-credit-2026-07-01"`

  - `"agent-memory-2026-07-22"`

  - `"mid-conversation-tool-changes-2026-07-01"`

  - `"compact-2026-01-12"`

  - `"computer-use-2025-11-24"`

  - `"mcp-tunnels-2026-06-22"`

  - `"structured-outputs-2025-11-13"`

  - `"task-budgets-2026-03-13"`

  - `"thinking-display-updates-2026-08-18"`

  - `"mid-conversation-output-config-2026-07-01"`

  - `"thinking-binding-controls-2026-08-01"`

  - `"mid-conversation-system-clear-at-2026-08-21"`

  - `"compact-2026-09-04"`

  - `"inline-tools-2026-09-15"`

  - `"mcp-client-2026-09-15"`

  - `"ce-plugins-2026-09-01"`

  - `"spend-limit-reads-2026-09-26"`

  - `"telemetry-destinations-2026-08-11"`

  - `"webhooks-2026-10-07"`

  - `"admin-user-sign-out-2026-10-08"`

  - `"message-threads-2026-08-12"`

  - `"analytics-usage-cost-2026-08-24"`

  - `"experimental-claude-tag-2026-10-21"`

  - `"admin-ip-allowlist-2026-10-22"`

  - `"ce-claude-code-managed-settings-2026-10-06"`

  - `"ce-connectors-2026-09-16"`

  - `"ce-project-tags-2026-10-09"`

  - `"efs-2026-10-01"`

  - `"google-managed-data-controls-2026-09-01"`

  - `"mcp-client-2026-11-21"`

  - `"platform-efs-attestation-2026-11-05"`

  - `"resumption-2026-10-08"`

  - `"thinking-display-titles-2026-12-01"`

  - `"user-profiles-billing-2026-10-01"`

- `"anthropic-workspace-id": optional string`

  Optional header to select the Workspace for this request. The value is a Workspace ID (for example, `wrkspc_011CZkZaBF1tNoB5wlCeusgy`).

  Only needed for credentials that can act on more than one Workspace. A credential that belongs to a specific Workspace may omit it; if sent, it must match that Workspace.

### Errors

Any method can also return the general [HTTP errors](https://platform.claude.com/docs/en/api/errors?sdk=http).

Each code below is the value of `error.details.error_code` in the response body.

- `eligibility_list_file_retired` (HTTP status 404)

  The version's file has been retired. List the versions again and download the newest.

- `eligibility_list_not_found` (HTTP status 404)

  No version of an eligibility list that the organization can read has this ID.

- `authorization_check_unavailable` (HTTP status 503)

  One of the organization's approvals from Anthropic could not be read right now, so nothing was done. Retry, after the `Retry-After` delay if the response gives one.

### Example

```bash
curl https://api.anthropic.com/v1/user_profiles/eligibility_lists/$ELIGIBILITY_LIST_ID/content \
    -H 'anthropic-version: 2026-10-21' \
    -H 'anthropic-beta: platform-efs-attestation-2026-11-05' \
    -H "Authorization: Bearer $ANTHROPIC_API_KEY"
```

### Example (Claude Platform on AWS)

```bash
curl https://aws-external-anthropic.$AWS_REGION.api.aws/v1/user_profiles/eligibility_lists/$ELIGIBILITY_LIST_ID/content \
    -H 'anthropic-version: 2026-10-21' \
    -H 'anthropic-beta: platform-efs-attestation-2026-11-05' \
    --aws-sigv4 "aws:amz:$AWS_REGION:aws-external-anthropic" \
    --user "$AWS_ACCESS_KEY_ID:$AWS_SECRET_ACCESS_KEY" \
    -H "x-amz-security-token: $AWS_SESSION_TOKEN" \
    -H "anthropic-workspace-id: $ANTHROPIC_AWS_WORKSPACE_ID"
```

### Example (Google Cloud, Anthropic managed)

```bash
curl https://claude.googleapis.com/v1/projects/$ANTHROPIC_GOOGLE_CLOUD_PROJECT/locations/global/claudeOrganization/invoke/v1/user_profiles/eligibility_lists/$ELIGIBILITY_LIST_ID/content \
    -H 'anthropic-version: 2026-10-21' \
    -H 'anthropic-beta: platform-efs-attestation-2026-11-05' \
    -H "Authorization: Bearer $(gcloud auth application-default print-access-token)"
```

## Domain types

### Beta Eligibility List

- `BetaEligibilityList object`

  One version of an eligibility list: the organizations that Anthropic has determined meet the definition in one of its policies. Each version is complete, is one file, and never changes.

  - `type: "eligibility_list"`

    Object type. Always `eligibility_list`.

  - `id: string`

    Unique identifier for this version, prefixed `elst_`. Each version of a list has a new one.

  - `created_at: string`

    When Anthropic published this version, in RFC 3339 format.

    format: date-time

  - `file: BetaEligibilityListFile`

    The length and hash of this version's file, for checking a downloaded copy.

    - `sha256: string`

      The SHA-256 of the file's bytes, as 64 lowercase hexadecimal characters.

    - `size_bytes: number`

      The file's length in bytes.

      format: int32

  - `policy: string`

    The policy attestation key that names this version's list.

### Beta Eligibility List File

- `BetaEligibilityListFile object`

  The length and hash of a version's file: of the file itself, not of a compressed transfer.

  - `sha256: string`

    The SHA-256 of the file's bytes, as 64 lowercase hexadecimal characters.

  - `size_bytes: number`

    The file's length in bytes.

    format: int32

### Beta Eligibility List File Retired Error Details

- `BetaEligibilityListFileRetiredErrorDetails object`

  - `error_code: "eligibility_list_file_retired"`

### Beta Eligibility List Not Found Error Details

- `BetaEligibilityListNotFoundErrorDetails object`

  - `error_code: "eligibility_list_not_found"`

## Errors

### eligibility_list_file_retired

HTTP status 404

- `error_code: "eligibility_list_file_retired"`

  The version's file has been retired. List the versions again and download the newest.

  - `details: BetaEligibilityListFileRetiredErrorDetails`

    - `error_code: "eligibility_list_file_retired"`

### eligibility_list_not_found

HTTP status 404

- `error_code: "eligibility_list_not_found"`

  No version of an eligibility list that the organization can read has this ID.

  - `details: BetaEligibilityListNotFoundErrorDetails`

    - `error_code: "eligibility_list_not_found"`