---
title: Enable API Key
url: https://platform.claude.com/docs/en/api/beta/organization/api_keys/enable
---

# Enable API Key

**POST** `/v1/organizations/api_keys/{api_key_id}/enable`

Turn a disabled API key back on.

Its `status` becomes `active`. An archived or expired API key can't be turned back
on, and a disabled Admin API key can be turned back on only in the Console.

## Path parameters

- `api_key_id: string`

  ID of the API key.

## Headers

- `"anthropic-version": optional string`

  The version of the Claude API you want to use.

  Read more about versioning and our version history [here](https://platform.claude.com/docs/en/api/versioning?sdk=http).

## Returns

- `BetaAPIKey object`

  - `type: "api_key"`

    Object type.

    For API Keys, this is always `"api_key"`.

    default: api_key

  - `id: string`

    ID of the API key.

  - `created_at: string`

    RFC 3339 datetime string indicating when the API Key was created.

    format: date-time

  - `created_by: BetaAPIKeyCreatedBy or null`

    The ID and type of the actor that created the API key, or `null` when the
    creator is not recorded (legacy, workload-identity-federated, or
    system-created keys).

    - `type: "service_account" or "user"`

      Type of the actor that created the object.

      - `"service_account"`

      - `"user"`

    - `id: string`

      ID of the actor that created the object.

  - `expires_at: string or null`

    RFC 3339 datetime string indicating when the API Key expires, or `null` if it never expires.

    format: date-time

  - `key_type: BetaAPIKeyType`

    Type of the API key.

    - `"user"` or `"service_account"`: acts as the user or service account in `principal`.
    - `"legacy_workspace"`: has a Workspace and no `principal`.
    - `"legacy_admin"`: an Admin API key, which has no Workspace and no `principal`.

    No type will ever need more data, because `principal` and `scope` hold it.

    - `"legacy_admin"`

    - `"legacy_workspace"`

    - `"service_account"`

    - `"user"`

  - `name: string`

    Name of the API key.

  - `partial_key_hint: string or null`

    Partially redacted hint for the API key.

  - `principal: BetaAPIKeyUserActor or BetaAPIKeyServiceAccountActor or null`

    The principal the API key acts as (a User or a Service Account), or `null` if the API key is not bound to a principal.

    - `BetaAPIKeyUserActor object`

      - `type: "user_actor"`

        Principal type. Always `"user_actor"` for a User.

        default: user_actor

      - `user_id: string`

        ID of the User the API key acts as.

    - `BetaAPIKeyServiceAccountActor object`

      - `type: "service_account_actor"`

        Principal type. Always `"service_account_actor"` for a Service Account.

        default: service_account_actor

      - `service_account_id: string`

        ID of the Service Account the API key acts as.

  - `scope: BetaAPIKeyOrganizationScope or BetaAPIKeyWorkspaceScope`

    Where the API key belongs: its Workspace (`{"type": "workspace", "workspace_id": "wrkspc_..."}`, with the Workspace's real ID even when it is the organization's default Workspace), or the organization (`{"type": "organization"}`) for an Admin API key or a principal-bound API key that has no Workspace.

    - `BetaAPIKeyOrganizationScope object`

      - `type: "organization"`

        Scope type. Always `"organization"`: the API key has no Workspace. Only a principal-bound API key or an Admin API key can have this scope.

        default: organization

    - `BetaAPIKeyWorkspaceScope object`

      - `type: "workspace"`

        Scope type. Always `"workspace"`: the API key belongs to one Workspace.

        default: workspace

      - `workspace_id: string`

        ID of the Workspace the API key belongs to, including when it is the organization's default Workspace.

  - `status: "active" or "archived" or "expired" or "inactive"`

    Status of the API key.

    - `"active"`

    - `"archived"`

    - `"expired"`

    - `"inactive"`

## Errors

Any method can also return the general [HTTP errors](https://platform.claude.com/docs/en/api/errors?sdk=http).

Each code below is the value of `error.details.error_code` in the response body.

- `org_api_key_limit_exceeded` (HTTP status 400)

  The organization has reached its limit of active API keys.

- `workspace_api_key_limit_exceeded` (HTTP status 400)

  The workspace has reached its limit of active API keys.

- `api_key_requester_unconfirmed` (HTTP status 403)

  The API could not confirm that this request came from your organization, so it refused a change to an API key. If you were updating an API key, the key did not change. If you were archiving a service account, it is archived, but some of its API keys are not. If you were removing a user, they are still a member, but they may be signed out and some of their API keys may be turned off. It is safe to send the same request again. If the error continues, contact Anthropic support and give them the `request_id` from this response.

- `sandbox_egress_restricted` (HTTP status 403)

  The request came from a Claude sandbox with restricted network access, which is not allowed to make this request. Send it from outside the sandbox, or from a sandbox with unrestricted network access.

## Example

```bash
curl https://api.anthropic.com/v1/organizations/api_keys/$API_KEY_ID/enable \
    -X POST \
    -H 'Content-Length: 0' \
    -H 'anthropic-version: 2026-10-21' \
    -H "Authorization: Bearer $ANTHROPIC_API_KEY"
```

### Response (200)

```json
{
  "id": "apikey_01BcDeFgHjKmNpQrStUvWxYz",
  "created_at": "2024-10-30T23:58:27.427722Z",
  "created_by": {
    "id": "user_01WxYzAbCdEfGhJkMnPqRsTu",
    "type": "user"
  },
  "expires_at": "2024-10-30T23:58:27.427722Z",
  "key_type": "user",
  "name": "Developer Key",
  "partial_key_hint": "sk-ant-api03-R2D...igAA",
  "principal": {
    "type": "user_actor",
    "user_id": "user_01WxYzAbCdEfGhJkMnPqRsTu"
  },
  "scope": {
    "type": "workspace",
    "workspace_id": "wrkspc_01AbCdEfGhJkLmNpQrStUvWx"
  },
  "status": "active",
  "type": "api_key"
}
```