---
title: Enrollments
url: https://platform.claude.com/docs/en/api/beta/organization/academy/enrollments
---

# Enrollments

## List Academy Enrollments

**GET** `/v1/organizations/academy/enrollments`

List the Academy Enrollments of the organization's members. Each one shows a member's progress in one Claude Academy course.

The list includes only current members' enrollments that count toward the organization. An enrollment usually counts toward the organization that the member was signed in to when they enrolled. An enrollment can leave the list without notice, such as when a member leaves the organization or deletes their Claude Academy data.

**Accepted credentials:** an Admin API key with the `read:academy` scope.

This endpoint is available to Claude Enterprise organizations only. It is not available to Claude Platform (Claude Console) organizations, or to organizations with HIPAA readiness enabled.

### Query parameters

- `limit: optional number`

  Number of items to return per page.

  Defaults to `20`. Ranges from `1` to `1000`.

  default: 20, minimum: 1, maximum: 1000

- `order: optional "asc" or "desc"`

  Sort direction. Defaults to `desc`, newest first.

  default: desc

  - `"asc"`

  - `"desc"`

- `order_by: optional "created_at" or "updated_at"`

  Timestamp field to sort by. Defaults to `created_at`. Enrollments with the same timestamp are sorted by `id`.

  default: created_at

  - `"created_at"`

  - `"updated_at"`

- `page: optional string`

  Optionally set to the `next_page` token from the previous response.

  minLength: 1, maxLength: 1024

- `"updated_at[gt]": optional string`

  Filter by `updated_at`, as an RFC 3339 timestamp. Set `order_by=updated_at` too. You can combine [gte], [gt], [lte] and [lt]. [gte] and [gt] also return enrollments updated slightly before the timestamp.

  format: date-time

- `"updated_at[gte]": optional string`

  Filter by `updated_at`, as an RFC 3339 timestamp. Set `order_by=updated_at` too. You can combine [gte], [gt], [lte] and [lt]. [gte] and [gt] also return enrollments updated slightly before the timestamp.

  format: date-time

- `"updated_at[lt]": optional string`

  Filter by `updated_at`, as an RFC 3339 timestamp. Set `order_by=updated_at` too. You can combine [gte], [gt], [lte] and [lt]. [gte] and [gt] also return enrollments updated slightly before the timestamp.

  format: date-time

- `"updated_at[lte]": optional string`

  Filter by `updated_at`, as an RFC 3339 timestamp. Set `order_by=updated_at` too. You can combine [gte], [gt], [lte] and [lt]. [gte] and [gt] also return enrollments updated slightly before the timestamp.

  format: date-time

### Headers

- `"anthropic-version": optional string`

  The version of the Claude API you want to use.

  Read more about versioning and our version history [here](https://platform.claude.com/docs/en/api/versioning?sdk=http).

- `"anthropic-beta": optional array of AnthropicBeta`

  Optional header to specify the beta version(s) you want to use.

  - `string`

  - `"computer-use-2024-10-22"`

  - `"computer-use-2025-01-24"`

  - `"output-128k-2025-02-19"`

  - `"mcp-client-2025-04-04"`

  - `"mcp-client-2025-11-20"`

  - `"dev-full-thinking-2025-05-14"`

  - `"interleaved-thinking-2025-05-14"`

  - `"code-execution-2025-05-22"`

  - `"context-1m-2025-08-07"`

  - `"context-management-2025-06-27"`

  - `"model-context-window-exceeded-2025-08-26"`

  - `"fast-mode-2026-02-01"`

  - `"output-300k-2026-03-24"`

  - `"user-profiles-2026-03-24"`

  - `"user-profiles-2026-08-18"`

  - `"user-profiles-2026-09-04"`

  - `"advisor-tool-2026-03-01"`

  - `"managed-agents-2026-04-01"`

  - `"dreaming-2026-04-21"`

  - `"thinking-token-count-2026-05-13"`

  - `"server-side-fallback-2026-06-01"`

  - `"server-side-fallback-2026-07-01"`

  - `"fallback-credit-2026-06-01"`

  - `"fallback-credit-2026-07-01"`

  - `"agent-memory-2026-07-22"`

  - `"mid-conversation-tool-changes-2026-07-01"`

  - `"compact-2026-01-12"`

  - `"computer-use-2025-11-24"`

  - `"mcp-tunnels-2026-06-22"`

  - `"structured-outputs-2025-11-13"`

  - `"task-budgets-2026-03-13"`

  - `"thinking-display-updates-2026-08-18"`

  - `"mid-conversation-output-config-2026-07-01"`

  - `"thinking-binding-controls-2026-08-01"`

  - `"mid-conversation-system-clear-at-2026-08-21"`

  - `"compact-2026-09-04"`

  - `"inline-tools-2026-09-15"`

  - `"mcp-client-2026-09-15"`

  - `"ce-plugins-2026-09-01"`

  - `"spend-limit-reads-2026-09-26"`

  - `"telemetry-destinations-2026-08-11"`

  - `"webhooks-2026-10-07"`

  - `"admin-user-sign-out-2026-10-08"`

  - `"message-threads-2026-08-12"`

  - `"analytics-usage-cost-2026-08-24"`

  - `"experimental-claude-tag-2026-10-21"`

  - `"admin-ip-allowlist-2026-10-22"`

  - `"ce-claude-code-managed-settings-2026-10-06"`

  - `"ce-connectors-2026-09-16"`

  - `"ce-project-tags-2026-10-09"`

  - `"efs-2026-10-01"`

  - `"google-managed-data-controls-2026-09-01"`

  - `"mcp-client-2026-11-21"`

  - `"platform-efs-attestation-2026-11-05"`

  - `"resumption-2026-10-08"`

  - `"thinking-display-titles-2026-12-01"`

  - `"user-profiles-billing-2026-10-01"`

### Returns

- `data: array of BetaAcademyEnrollment`

  - `type: "academy_enrollment"`

    default: academy_enrollment

  - `id: string`

    Tagged ID of the enrollment (`acen_` prefix).

  - `actor: BetaAcademyEnrollmentActor`

    The member whose enrollment this is. Check `type` before reading the other fields, because other types can be added.

    - `BetaAcademyEnrollmentUserActor object`

      The member whose enrollment this is.

      - `type: "user_actor"`

        default: user_actor

      - `email_address: string or null`

        The member's email address; null if they have no verified one.

      - `user_id: string`

        Tagged ID of the user (`user_` prefix).

  - `badge_issued_at: string or null`

    RFC 3339 timestamp of when the member's badge for the course was issued; null while the member has no badge.

    format: date-time

  - `course_id: string`

    ID of the course (`acco_` prefix).

  - `course_title: string or null`

    The course's current title, in English; null when the course is no longer offered to the organization.

  - `created_at: string`

    RFC 3339 timestamp of when the member first enrolled.

    format: date-time

  - `status: BetaAcademyEnrollmentStatus`

    How far the member got. Treat a `type` that you do not recognize as not completed.

    - `BetaAcademyEnrollmentEnrolledStatus object`

      The member has enrolled.

      - `type: "enrolled"`

        default: enrolled

    - `BetaAcademyEnrollmentInProgressStatus object`

      The member has started a lesson.

      - `type: "in_progress"`

        default: in_progress

    - `BetaAcademyEnrollmentCompletedStatus object`

      The member has completed the course.

      - `type: "completed"`

        default: completed

      - `completed_at: string or null`

        RFC 3339 timestamp of when the member completed the course; null when the date is not known.

        format: date-time

    - `BetaAcademyEnrollmentWithdrawnStatus object`

      The member has withdrawn from the course.

      - `type: "withdrawn"`

        default: withdrawn

  - `updated_at: string`

    RFC 3339 timestamp of the latest of: when Claude Academy recorded the enrollment, the last change to `status` or `badge_issued_at`, and when the member moved the enrollment to this organization.

    format: date-time

- `next_page: string or null`

  Token to provide in as `page` in the subsequent request to retrieve the next page of data.

### Example

```bash
curl https://api.anthropic.com/v1/organizations/academy/enrollments \
    -H 'anthropic-version: 2026-10-21' \
    -H "Authorization: Bearer $ANTHROPIC_API_KEY"
```

#### Response (200)

```json
{
  "data": [
    {
      "id": "acen_01HXYZABCDEFGH",
      "actor": {
        "email_address": "user@example.com",
        "type": "user_actor",
        "user_id": "user_01WxYzAbCdEfGhJkMnPqRsTu"
      },
      "badge_issued_at": "2026-12-08T18:04:10Z",
      "course_id": "acco_tk9do23ky8ac",
      "course_title": "Claude Code 101",
      "created_at": "2026-12-03T16:20:00Z",
      "status": {
        "type": "enrolled"
      },
      "type": "academy_enrollment",
      "updated_at": "2026-12-08T18:04:10Z"
    }
  ],
  "next_page": "next_page"
}
```

## Domain types

### Beta Academy Enrollment

- `BetaAcademyEnrollment object`

  One member's record in one Claude Academy course.

  - `type: "academy_enrollment"`

    default: academy_enrollment

  - `id: string`

    Tagged ID of the enrollment (`acen_` prefix).

  - `actor: BetaAcademyEnrollmentActor`

    The member whose enrollment this is. Check `type` before reading the other fields, because other types can be added.

    - `BetaAcademyEnrollmentUserActor object`

      The member whose enrollment this is.

      - `type: "user_actor"`

        default: user_actor

      - `email_address: string or null`

        The member's email address; null if they have no verified one.

      - `user_id: string`

        Tagged ID of the user (`user_` prefix).

  - `badge_issued_at: string or null`

    RFC 3339 timestamp of when the member's badge for the course was issued; null while the member has no badge.

    format: date-time

  - `course_id: string`

    ID of the course (`acco_` prefix).

  - `course_title: string or null`

    The course's current title, in English; null when the course is no longer offered to the organization.

  - `created_at: string`

    RFC 3339 timestamp of when the member first enrolled.

    format: date-time

  - `status: BetaAcademyEnrollmentStatus`

    How far the member got. Treat a `type` that you do not recognize as not completed.

    - `BetaAcademyEnrollmentEnrolledStatus object`

      The member has enrolled.

      - `type: "enrolled"`

        default: enrolled

    - `BetaAcademyEnrollmentInProgressStatus object`

      The member has started a lesson.

      - `type: "in_progress"`

        default: in_progress

    - `BetaAcademyEnrollmentCompletedStatus object`

      The member has completed the course.

      - `type: "completed"`

        default: completed

      - `completed_at: string or null`

        RFC 3339 timestamp of when the member completed the course; null when the date is not known.

        format: date-time

    - `BetaAcademyEnrollmentWithdrawnStatus object`

      The member has withdrawn from the course.

      - `type: "withdrawn"`

        default: withdrawn

  - `updated_at: string`

    RFC 3339 timestamp of the latest of: when Claude Academy recorded the enrollment, the last change to `status` or `badge_issued_at`, and when the member moved the enrollment to this organization.

    format: date-time

### Beta Academy Enrollment Actor

- `BetaAcademyEnrollmentActor = BetaAcademyEnrollmentUserActor`

  - `BetaAcademyEnrollmentUserActor object`

    The member whose enrollment this is.

    - `type: "user_actor"`

      default: user_actor

    - `email_address: string or null`

      The member's email address; null if they have no verified one.

    - `user_id: string`

      Tagged ID of the user (`user_` prefix).

### Beta Academy Enrollment Completed Status

- `BetaAcademyEnrollmentCompletedStatus object`

  The member has completed the course.

  - `type: "completed"`

    default: completed

  - `completed_at: string or null`

    RFC 3339 timestamp of when the member completed the course; null when the date is not known.

    format: date-time

### Beta Academy Enrollment Enrolled Status

- `BetaAcademyEnrollmentEnrolledStatus object`

  The member has enrolled.

  - `type: "enrolled"`

    default: enrolled

### Beta Academy Enrollment In Progress Status

- `BetaAcademyEnrollmentInProgressStatus object`

  The member has started a lesson.

  - `type: "in_progress"`

    default: in_progress

### Beta Academy Enrollment Status

- `BetaAcademyEnrollmentStatus = BetaAcademyEnrollmentEnrolledStatus or BetaAcademyEnrollmentInProgressStatus or BetaAcademyEnrollmentCompletedStatus or BetaAcademyEnrollmentWithdrawnStatus`

  - `BetaAcademyEnrollmentEnrolledStatus object`

    The member has enrolled.

    - `type: "enrolled"`

      default: enrolled

  - `BetaAcademyEnrollmentInProgressStatus object`

    The member has started a lesson.

    - `type: "in_progress"`

      default: in_progress

  - `BetaAcademyEnrollmentCompletedStatus object`

    The member has completed the course.

    - `type: "completed"`

      default: completed

    - `completed_at: string or null`

      RFC 3339 timestamp of when the member completed the course; null when the date is not known.

      format: date-time

  - `BetaAcademyEnrollmentWithdrawnStatus object`

    The member has withdrawn from the course.

    - `type: "withdrawn"`

      default: withdrawn

### Beta Academy Enrollment User Actor

- `BetaAcademyEnrollmentUserActor object`

  The member whose enrollment this is.

  - `type: "user_actor"`

    default: user_actor

  - `email_address: string or null`

    The member's email address; null if they have no verified one.

  - `user_id: string`

    Tagged ID of the user (`user_` prefix).

### Beta Academy Enrollment Withdrawn Status

- `BetaAcademyEnrollmentWithdrawnStatus object`

  The member has withdrawn from the course.

  - `type: "withdrawn"`

    default: withdrawn