---
title: Environments
url: https://platform.claude.com/docs/en/api/beta/environments
---

# Environments

## Create Environment

**POST** `/v1/environments`

Create a new environment with the specified configuration.

### Headers

- `"anthropic-version": optional string`

  The version of the Claude API you want to use.

  Read more about versioning and our version history [here](https://platform.claude.com/docs/en/api/versioning?sdk=http).

- `"anthropic-beta": optional array of AnthropicBeta`

  Optional header to specify the beta version(s) you want to use.

  - `string`

  - `"computer-use-2024-10-22"`

  - `"computer-use-2025-01-24"`

  - `"output-128k-2025-02-19"`

  - `"mcp-client-2025-04-04"`

  - `"mcp-client-2025-11-20"`

  - `"dev-full-thinking-2025-05-14"`

  - `"interleaved-thinking-2025-05-14"`

  - `"code-execution-2025-05-22"`

  - `"context-1m-2025-08-07"`

  - `"context-management-2025-06-27"`

  - `"model-context-window-exceeded-2025-08-26"`

  - `"fast-mode-2026-02-01"`

  - `"output-300k-2026-03-24"`

  - `"user-profiles-2026-03-24"`

  - `"user-profiles-2026-08-18"`

  - `"user-profiles-2026-09-04"`

  - `"advisor-tool-2026-03-01"`

  - `"managed-agents-2026-04-01"`

  - `"dreaming-2026-04-21"`

  - `"thinking-token-count-2026-05-13"`

  - `"server-side-fallback-2026-06-01"`

  - `"server-side-fallback-2026-07-01"`

  - `"fallback-credit-2026-06-01"`

  - `"fallback-credit-2026-07-01"`

  - `"agent-memory-2026-07-22"`

  - `"mid-conversation-tool-changes-2026-07-01"`

  - `"compact-2026-01-12"`

  - `"computer-use-2025-11-24"`

  - `"mcp-tunnels-2026-06-22"`

  - `"structured-outputs-2025-11-13"`

  - `"task-budgets-2026-03-13"`

  - `"thinking-display-updates-2026-08-18"`

  - `"mid-conversation-output-config-2026-07-01"`

  - `"thinking-binding-controls-2026-08-01"`

  - `"mid-conversation-system-clear-at-2026-08-21"`

  - `"compact-2026-09-04"`

  - `"inline-tools-2026-09-15"`

  - `"mcp-client-2026-09-15"`

  - `"ce-plugins-2026-09-01"`

  - `"spend-limit-reads-2026-09-26"`

  - `"telemetry-destinations-2026-08-11"`

  - `"webhooks-2026-10-07"`

  - `"admin-user-sign-out-2026-10-08"`

  - `"message-threads-2026-08-12"`

  - `"analytics-usage-cost-2026-08-24"`

  - `"experimental-claude-tag-2026-10-21"`

  - `"admin-ip-allowlist-2026-10-22"`

  - `"ce-claude-code-managed-settings-2026-10-06"`

  - `"ce-connectors-2026-09-16"`

  - `"ce-project-tags-2026-10-09"`

  - `"efs-2026-10-01"`

  - `"google-managed-data-controls-2026-09-01"`

  - `"mcp-client-2026-11-21"`

  - `"platform-efs-attestation-2026-11-05"`

  - `"resumption-2026-10-08"`

  - `"thinking-display-titles-2026-12-01"`

  - `"user-profiles-billing-2026-10-01"`

- `"anthropic-workspace-id": optional string`

  Optional header to select the Workspace for this request. The value is a Workspace ID (for example, `wrkspc_011CZkZaBF1tNoB5wlCeusgy`).

  Only needed for credentials that can act on more than one Workspace. A credential that belongs to a specific Workspace may omit it; if sent, it must match that Workspace.

### Body parameters

- `name: string`

  Human-readable name for the environment

  minLength: 1, maxLength: 256

- `config: optional BetaCloudConfigParams or BetaSelfHostedConfigParams or null`

  Environment configuration

  - `BetaCloudConfigParams object`

    Request params for `cloud` environment configuration.

    Fields default to null; on update, omitted fields preserve the
    existing value.

    - `type: "cloud"`

      Environment type

    - `networking: optional BetaUnrestrictedNetwork or BetaLimitedNetworkParams or null`

      Network configuration policy. Omit on update to preserve the existing value.

      - `BetaUnrestrictedNetwork object`

        Unrestricted network access.

        - `type: "unrestricted"`

          Network policy type

      - `BetaLimitedNetworkParams object`

        Limited network request params.

        Fields default to null; on update, omitted fields preserve the
        existing value.

        - `type: "limited"`

          Network policy type

        - `allow_mcp_servers: optional boolean or null`

          Permits outbound access to MCP server endpoints configured on the agent, beyond those listed in the `allowed_hosts` array. Defaults to `false`.

        - `allow_package_managers: optional boolean or null`

          Permits outbound access to public package registries (PyPI, npm, etc.) beyond those listed in the `allowed_hosts` array. Defaults to `false` on creation. Must be `true` when `packages` are specified.

        - `allowed_hosts: optional array of string or null`

          Specifies domains the container can reach.

    - `packages: optional BetaPackagesParams or null`

      Package manager configuration. Under `limited` networking, requires `networking.allow_package_managers` to be `true`. Omit on update to preserve the existing value.

      - `type: optional "packages"`

        Package configuration type

        default: packages

      - `apt: optional array of string or null`

        Ubuntu/Debian packages to install

      - `cargo: optional array of string or null`

        Rust packages to install

      - `gem: optional array of string or null`

        Ruby packages to install

      - `go: optional array of string or null`

        Go packages to install

      - `npm: optional array of string or null`

        Node.js packages to install

      - `pip: optional array of string or null`

        Python packages to install

  - `BetaSelfHostedConfigParams object`

    Request params for `self_hosted` environment configuration.

    - `type: "self_hosted"`

      Environment type

- `description: optional string or null`

  Optional description of the environment

  maxLength: 1024

- `metadata: optional map[string]`

  User-provided metadata key-value pairs

- `scope: optional "organization" or "account" or null`

  The visibility scope for this environment. 'organization' makes the environment visible to all accounts. 'account' restricts visibility to the owning account only. API organizations support only 'organization'; 'account' is rejected. If not specified, defaults based on organization type.

  - `"organization"`

  - `"account"`

### Returns

- `BetaEnvironment object`

  Unified Environment resource for both cloud and self-hosted environments.

  - `type: "environment"`

    The type of object (always 'environment')

    default: environment

  - `id: string`

    Environment identifier (e.g., 'env_...')

  - `archived_at: string or null`

    RFC 3339 timestamp when environment was archived, or null if not archived

  - `config: BetaCloudConfig or BetaSelfHostedConfig`

    Environment configuration (either Anthropic Cloud or self-hosted)

    - `BetaCloudConfig object`

      `cloud` environment configuration.

      - `type: "cloud"`

        Environment type

      - `networking: BetaUnrestrictedNetwork or BetaLimitedNetwork`

        Network configuration policy.

        - `BetaUnrestrictedNetwork object`

          Unrestricted network access.

          - `type: "unrestricted"`

            Network policy type

        - `BetaLimitedNetwork object`

          Limited network access.

          - `type: "limited"`

            Network policy type

          - `allow_mcp_servers: boolean`

            Permits outbound access to MCP server endpoints configured on the agent, beyond those listed in the `allowed_hosts` array.

          - `allow_package_managers: boolean`

            Permits outbound access to public package registries (PyPI, npm, etc.) beyond those listed in the `allowed_hosts` array.

          - `allowed_hosts: array of string`

            Specifies domains the container can reach.

      - `packages: BetaPackages`

        Package manager configuration.

        - `type: optional "packages"`

          Package configuration type

          default: packages

        - `apt: array of string`

          Ubuntu/Debian packages to install

        - `cargo: array of string`

          Rust packages to install

        - `gem: array of string`

          Ruby packages to install

        - `go: array of string`

          Go packages to install

        - `npm: array of string`

          Node.js packages to install

        - `pip: array of string`

          Python packages to install

    - `BetaSelfHostedConfig object`

      Configuration for self-hosted environments.

      - `type: "self_hosted"`

        Environment type

  - `created_at: string`

    RFC 3339 timestamp when environment was created

  - `description: string or null`

    User-provided description for the environment; null when unset

  - `metadata: map[string]`

    User-provided metadata key-value pairs

  - `name: string`

    Human-readable name for the environment

  - `updated_at: string`

    RFC 3339 timestamp when environment was last updated

  - `scope: optional "organization" or "account"`

    The visibility scope for this environment. 'organization' means visible to all accounts. 'account' means visible only to the owning account.

    - `"organization"`

    - `"account"`

### Errors

Any method can also return the general [HTTP errors](https://platform.claude.com/docs/en/api/errors?sdk=http).

Each code below is the value of `error.details.error_code` in the response body.

- `claude_code_key_creator_not_member` (HTTP status 400)

  The API key belongs to the Claude Code workspace, and the user who created it is no longer a member of the organization or of that workspace.

- `organization_on_hold` (HTTP status 400)

  Anthropic has disabled the organization for trust and safety reasons. An organization disabled for any other reason, such as billing, does not get this code. `appeal_url`, when present, is where the organization can appeal.

- `environment_create_disabled` (HTTP status 403)

  Anthropic has turned off creating environments for this organization. Existing environments still work.

### Example

```bash
curl https://api.anthropic.com/v1/environments \
    -H 'Content-Type: application/json' \
    -H 'anthropic-version: 2026-10-21' \
    -H 'anthropic-beta: managed-agents-2026-04-01' \
    -H "Authorization: Bearer $ANTHROPIC_API_KEY" \
    -d '{
          "name": "python-data-analysis",
          "config": {
            "type": "cloud",
            "networking": {
              "type": "limited",
              "allow_package_managers": true,
              "allowed_hosts": [
                "api.example.com"
              ]
            },
            "packages": {
              "pip": [
                "pandas",
                "numpy"
              ]
            }
          },
          "description": "Python environment with data-analysis packages."
        }'
```

#### Response (200)

```json
{
  "id": "env_011CZkZ9X2dpNyB7HsEFoRfW",
  "archived_at": null,
  "config": {
    "networking": {
      "allow_mcp_servers": false,
      "allow_package_managers": true,
      "allowed_hosts": [
        "api.example.com"
      ],
      "type": "limited"
    },
    "packages": {
      "apt": [],
      "cargo": [],
      "gem": [],
      "go": [],
      "npm": [],
      "pip": [
        "pandas",
        "numpy"
      ],
      "type": "packages"
    },
    "type": "cloud"
  },
  "created_at": "2026-03-15T10:00:00Z",
  "description": "Python environment with data-analysis packages.",
  "metadata": {},
  "name": "python-data-analysis",
  "type": "environment",
  "updated_at": "2026-03-15T10:00:00Z",
  "scope": "organization"
}
```

### Example (Claude Platform on AWS)

```bash
curl https://aws-external-anthropic.$AWS_REGION.api.aws/v1/environments \
    -H 'Content-Type: application/json' \
    -H 'anthropic-version: 2026-10-21' \
    -H 'anthropic-beta: managed-agents-2026-04-01' \
    --aws-sigv4 "aws:amz:$AWS_REGION:aws-external-anthropic" \
    --user "$AWS_ACCESS_KEY_ID:$AWS_SECRET_ACCESS_KEY" \
    -H "x-amz-security-token: $AWS_SESSION_TOKEN" \
    -H "anthropic-workspace-id: $ANTHROPIC_AWS_WORKSPACE_ID" \
    -d '{
          "name": "python-data-analysis",
          "config": {
            "type": "cloud",
            "networking": {
              "type": "limited",
              "allow_package_managers": true,
              "allowed_hosts": [
                "api.example.com"
              ]
            },
            "packages": {
              "pip": [
                "pandas",
                "numpy"
              ]
            }
          },
          "description": "Python environment with data-analysis packages."
        }'
```

### Example (Google Cloud, Anthropic managed)

```bash
curl https://claude.googleapis.com/v1/projects/$ANTHROPIC_GOOGLE_CLOUD_PROJECT/locations/global/workspaces/$ANTHROPIC_GOOGLE_CLOUD_WORKSPACE_ID/invoke/v1/environments \
    -H 'Content-Type: application/json' \
    -H 'anthropic-version: 2026-10-21' \
    -H 'anthropic-beta: managed-agents-2026-04-01' \
    -H "Authorization: Bearer $(gcloud auth application-default print-access-token)" \
    -d '{
          "name": "python-data-analysis",
          "config": {
            "type": "cloud",
            "networking": {
              "type": "limited",
              "allow_package_managers": true,
              "allowed_hosts": [
                "api.example.com"
              ]
            },
            "packages": {
              "pip": [
                "pandas",
                "numpy"
              ]
            }
          },
          "description": "Python environment with data-analysis packages."
        }'
```

## List Environments

**GET** `/v1/environments`

List environments with pagination support.

### Query parameters

- `include_archived: optional boolean`

  Include archived environments in the response

  default: false

- `limit: optional number`

  Maximum number of environments to return

  default: 20, minimum: 1, maximum: 1000

- `page: optional string`

  Opaque cursor from previous response for pagination. Pass the `next_page` value from the previous response.

### Headers

- `"anthropic-version": optional string`

  The version of the Claude API you want to use.

  Read more about versioning and our version history [here](https://platform.claude.com/docs/en/api/versioning?sdk=http).

- `"anthropic-beta": optional array of AnthropicBeta`

  Optional header to specify the beta version(s) you want to use.

  - `string`

  - `"computer-use-2024-10-22"`

  - `"computer-use-2025-01-24"`

  - `"output-128k-2025-02-19"`

  - `"mcp-client-2025-04-04"`

  - `"mcp-client-2025-11-20"`

  - `"dev-full-thinking-2025-05-14"`

  - `"interleaved-thinking-2025-05-14"`

  - `"code-execution-2025-05-22"`

  - `"context-1m-2025-08-07"`

  - `"context-management-2025-06-27"`

  - `"model-context-window-exceeded-2025-08-26"`

  - `"fast-mode-2026-02-01"`

  - `"output-300k-2026-03-24"`

  - `"user-profiles-2026-03-24"`

  - `"user-profiles-2026-08-18"`

  - `"user-profiles-2026-09-04"`

  - `"advisor-tool-2026-03-01"`

  - `"managed-agents-2026-04-01"`

  - `"dreaming-2026-04-21"`

  - `"thinking-token-count-2026-05-13"`

  - `"server-side-fallback-2026-06-01"`

  - `"server-side-fallback-2026-07-01"`

  - `"fallback-credit-2026-06-01"`

  - `"fallback-credit-2026-07-01"`

  - `"agent-memory-2026-07-22"`

  - `"mid-conversation-tool-changes-2026-07-01"`

  - `"compact-2026-01-12"`

  - `"computer-use-2025-11-24"`

  - `"mcp-tunnels-2026-06-22"`

  - `"structured-outputs-2025-11-13"`

  - `"task-budgets-2026-03-13"`

  - `"thinking-display-updates-2026-08-18"`

  - `"mid-conversation-output-config-2026-07-01"`

  - `"thinking-binding-controls-2026-08-01"`

  - `"mid-conversation-system-clear-at-2026-08-21"`

  - `"compact-2026-09-04"`

  - `"inline-tools-2026-09-15"`

  - `"mcp-client-2026-09-15"`

  - `"ce-plugins-2026-09-01"`

  - `"spend-limit-reads-2026-09-26"`

  - `"telemetry-destinations-2026-08-11"`

  - `"webhooks-2026-10-07"`

  - `"admin-user-sign-out-2026-10-08"`

  - `"message-threads-2026-08-12"`

  - `"analytics-usage-cost-2026-08-24"`

  - `"experimental-claude-tag-2026-10-21"`

  - `"admin-ip-allowlist-2026-10-22"`

  - `"ce-claude-code-managed-settings-2026-10-06"`

  - `"ce-connectors-2026-09-16"`

  - `"ce-project-tags-2026-10-09"`

  - `"efs-2026-10-01"`

  - `"google-managed-data-controls-2026-09-01"`

  - `"mcp-client-2026-11-21"`

  - `"platform-efs-attestation-2026-11-05"`

  - `"resumption-2026-10-08"`

  - `"thinking-display-titles-2026-12-01"`

  - `"user-profiles-billing-2026-10-01"`

- `"anthropic-workspace-id": optional string`

  Optional header to select the Workspace for this request. The value is a Workspace ID (for example, `wrkspc_011CZkZaBF1tNoB5wlCeusgy`).

  Only needed for credentials that can act on more than one Workspace. A credential that belongs to a specific Workspace may omit it; if sent, it must match that Workspace.

### Returns

- `data: array of BetaEnvironment`

  List of environments.

  - `type: "environment"`

    The type of object (always 'environment')

    default: environment

  - `id: string`

    Environment identifier (e.g., 'env_...')

  - `archived_at: string or null`

    RFC 3339 timestamp when environment was archived, or null if not archived

  - `config: BetaCloudConfig or BetaSelfHostedConfig`

    Environment configuration (either Anthropic Cloud or self-hosted)

    - `BetaCloudConfig object`

      `cloud` environment configuration.

      - `type: "cloud"`

        Environment type

      - `networking: BetaUnrestrictedNetwork or BetaLimitedNetwork`

        Network configuration policy.

        - `BetaUnrestrictedNetwork object`

          Unrestricted network access.

          - `type: "unrestricted"`

            Network policy type

        - `BetaLimitedNetwork object`

          Limited network access.

          - `type: "limited"`

            Network policy type

          - `allow_mcp_servers: boolean`

            Permits outbound access to MCP server endpoints configured on the agent, beyond those listed in the `allowed_hosts` array.

          - `allow_package_managers: boolean`

            Permits outbound access to public package registries (PyPI, npm, etc.) beyond those listed in the `allowed_hosts` array.

          - `allowed_hosts: array of string`

            Specifies domains the container can reach.

      - `packages: BetaPackages`

        Package manager configuration.

        - `type: optional "packages"`

          Package configuration type

          default: packages

        - `apt: array of string`

          Ubuntu/Debian packages to install

        - `cargo: array of string`

          Rust packages to install

        - `gem: array of string`

          Ruby packages to install

        - `go: array of string`

          Go packages to install

        - `npm: array of string`

          Node.js packages to install

        - `pip: array of string`

          Python packages to install

    - `BetaSelfHostedConfig object`

      Configuration for self-hosted environments.

      - `type: "self_hosted"`

        Environment type

  - `created_at: string`

    RFC 3339 timestamp when environment was created

  - `description: string or null`

    User-provided description for the environment; null when unset

  - `metadata: map[string]`

    User-provided metadata key-value pairs

  - `name: string`

    Human-readable name for the environment

  - `updated_at: string`

    RFC 3339 timestamp when environment was last updated

  - `scope: optional "organization" or "account"`

    The visibility scope for this environment. 'organization' means visible to all accounts. 'account' means visible only to the owning account.

    - `"organization"`

    - `"account"`

- `next_page: string or null`

  Token for fetching the next page of results. If `null`, there are no more results available. Pass this value to the `page` parameter in the next request.

### Errors

Any method can also return the general [HTTP errors](https://platform.claude.com/docs/en/api/errors?sdk=http).

Each code below is the value of `error.details.error_code` in the response body.

- `claude_code_key_creator_not_member` (HTTP status 400)

  The API key belongs to the Claude Code workspace, and the user who created it is no longer a member of the organization or of that workspace.

- `organization_on_hold` (HTTP status 400)

  Anthropic has disabled the organization for trust and safety reasons. An organization disabled for any other reason, such as billing, does not get this code. `appeal_url`, when present, is where the organization can appeal.

### Example

```bash
curl https://api.anthropic.com/v1/environments \
    -H 'anthropic-version: 2026-10-21' \
    -H 'anthropic-beta: managed-agents-2026-04-01' \
    -H "Authorization: Bearer $ANTHROPIC_API_KEY"
```

#### Response (200)

```json
{
  "data": [
    {
      "id": "env_011CZkZ9X2dpNyB7HsEFoRfW",
      "archived_at": null,
      "config": {
        "networking": {
          "allow_mcp_servers": false,
          "allow_package_managers": true,
          "allowed_hosts": [
            "api.example.com"
          ],
          "type": "limited"
        },
        "packages": {
          "apt": [],
          "cargo": [],
          "gem": [],
          "go": [],
          "npm": [],
          "pip": [
            "pandas",
            "numpy"
          ],
          "type": "packages"
        },
        "type": "cloud"
      },
      "created_at": "2026-03-15T10:00:00Z",
      "description": "Python environment with data-analysis packages.",
      "metadata": {},
      "name": "python-data-analysis",
      "type": "environment",
      "updated_at": "2026-03-15T10:00:00Z",
      "scope": "organization"
    }
  ],
  "next_page": "page_MjAyNS0wNS0xNFQwMDowMDowMFo="
}
```

### Example (Claude Platform on AWS)

```bash
curl https://aws-external-anthropic.$AWS_REGION.api.aws/v1/environments \
    -H 'anthropic-version: 2026-10-21' \
    -H 'anthropic-beta: managed-agents-2026-04-01' \
    --aws-sigv4 "aws:amz:$AWS_REGION:aws-external-anthropic" \
    --user "$AWS_ACCESS_KEY_ID:$AWS_SECRET_ACCESS_KEY" \
    -H "x-amz-security-token: $AWS_SESSION_TOKEN" \
    -H "anthropic-workspace-id: $ANTHROPIC_AWS_WORKSPACE_ID"
```

### Example (Google Cloud, Anthropic managed)

```bash
curl https://claude.googleapis.com/v1/projects/$ANTHROPIC_GOOGLE_CLOUD_PROJECT/locations/global/workspaces/$ANTHROPIC_GOOGLE_CLOUD_WORKSPACE_ID/invoke/v1/environments \
    -H 'anthropic-version: 2026-10-21' \
    -H 'anthropic-beta: managed-agents-2026-04-01' \
    -H "Authorization: Bearer $(gcloud auth application-default print-access-token)"
```

## Get Environment

**GET** `/v1/environments/{environment_id}`

Retrieve a specific environment by ID.

### Path parameters

- `environment_id: string`

### Headers

- `"anthropic-version": optional string`

  The version of the Claude API you want to use.

  Read more about versioning and our version history [here](https://platform.claude.com/docs/en/api/versioning?sdk=http).

- `"anthropic-beta": optional array of AnthropicBeta`

  Optional header to specify the beta version(s) you want to use.

  - `string`

  - `"computer-use-2024-10-22"`

  - `"computer-use-2025-01-24"`

  - `"output-128k-2025-02-19"`

  - `"mcp-client-2025-04-04"`

  - `"mcp-client-2025-11-20"`

  - `"dev-full-thinking-2025-05-14"`

  - `"interleaved-thinking-2025-05-14"`

  - `"code-execution-2025-05-22"`

  - `"context-1m-2025-08-07"`

  - `"context-management-2025-06-27"`

  - `"model-context-window-exceeded-2025-08-26"`

  - `"fast-mode-2026-02-01"`

  - `"output-300k-2026-03-24"`

  - `"user-profiles-2026-03-24"`

  - `"user-profiles-2026-08-18"`

  - `"user-profiles-2026-09-04"`

  - `"advisor-tool-2026-03-01"`

  - `"managed-agents-2026-04-01"`

  - `"dreaming-2026-04-21"`

  - `"thinking-token-count-2026-05-13"`

  - `"server-side-fallback-2026-06-01"`

  - `"server-side-fallback-2026-07-01"`

  - `"fallback-credit-2026-06-01"`

  - `"fallback-credit-2026-07-01"`

  - `"agent-memory-2026-07-22"`

  - `"mid-conversation-tool-changes-2026-07-01"`

  - `"compact-2026-01-12"`

  - `"computer-use-2025-11-24"`

  - `"mcp-tunnels-2026-06-22"`

  - `"structured-outputs-2025-11-13"`

  - `"task-budgets-2026-03-13"`

  - `"thinking-display-updates-2026-08-18"`

  - `"mid-conversation-output-config-2026-07-01"`

  - `"thinking-binding-controls-2026-08-01"`

  - `"mid-conversation-system-clear-at-2026-08-21"`

  - `"compact-2026-09-04"`

  - `"inline-tools-2026-09-15"`

  - `"mcp-client-2026-09-15"`

  - `"ce-plugins-2026-09-01"`

  - `"spend-limit-reads-2026-09-26"`

  - `"telemetry-destinations-2026-08-11"`

  - `"webhooks-2026-10-07"`

  - `"admin-user-sign-out-2026-10-08"`

  - `"message-threads-2026-08-12"`

  - `"analytics-usage-cost-2026-08-24"`

  - `"experimental-claude-tag-2026-10-21"`

  - `"admin-ip-allowlist-2026-10-22"`

  - `"ce-claude-code-managed-settings-2026-10-06"`

  - `"ce-connectors-2026-09-16"`

  - `"ce-project-tags-2026-10-09"`

  - `"efs-2026-10-01"`

  - `"google-managed-data-controls-2026-09-01"`

  - `"mcp-client-2026-11-21"`

  - `"platform-efs-attestation-2026-11-05"`

  - `"resumption-2026-10-08"`

  - `"thinking-display-titles-2026-12-01"`

  - `"user-profiles-billing-2026-10-01"`

- `"anthropic-workspace-id": optional string`

  Optional header to select the Workspace for this request. The value is a Workspace ID (for example, `wrkspc_011CZkZaBF1tNoB5wlCeusgy`).

  Only needed for credentials that can act on more than one Workspace. A credential that belongs to a specific Workspace may omit it; if sent, it must match that Workspace.

### Returns

- `BetaEnvironment object`

  Unified Environment resource for both cloud and self-hosted environments.

  - `type: "environment"`

    The type of object (always 'environment')

    default: environment

  - `id: string`

    Environment identifier (e.g., 'env_...')

  - `archived_at: string or null`

    RFC 3339 timestamp when environment was archived, or null if not archived

  - `config: BetaCloudConfig or BetaSelfHostedConfig`

    Environment configuration (either Anthropic Cloud or self-hosted)

    - `BetaCloudConfig object`

      `cloud` environment configuration.

      - `type: "cloud"`

        Environment type

      - `networking: BetaUnrestrictedNetwork or BetaLimitedNetwork`

        Network configuration policy.

        - `BetaUnrestrictedNetwork object`

          Unrestricted network access.

          - `type: "unrestricted"`

            Network policy type

        - `BetaLimitedNetwork object`

          Limited network access.

          - `type: "limited"`

            Network policy type

          - `allow_mcp_servers: boolean`

            Permits outbound access to MCP server endpoints configured on the agent, beyond those listed in the `allowed_hosts` array.

          - `allow_package_managers: boolean`

            Permits outbound access to public package registries (PyPI, npm, etc.) beyond those listed in the `allowed_hosts` array.

          - `allowed_hosts: array of string`

            Specifies domains the container can reach.

      - `packages: BetaPackages`

        Package manager configuration.

        - `type: optional "packages"`

          Package configuration type

          default: packages

        - `apt: array of string`

          Ubuntu/Debian packages to install

        - `cargo: array of string`

          Rust packages to install

        - `gem: array of string`

          Ruby packages to install

        - `go: array of string`

          Go packages to install

        - `npm: array of string`

          Node.js packages to install

        - `pip: array of string`

          Python packages to install

    - `BetaSelfHostedConfig object`

      Configuration for self-hosted environments.

      - `type: "self_hosted"`

        Environment type

  - `created_at: string`

    RFC 3339 timestamp when environment was created

  - `description: string or null`

    User-provided description for the environment; null when unset

  - `metadata: map[string]`

    User-provided metadata key-value pairs

  - `name: string`

    Human-readable name for the environment

  - `updated_at: string`

    RFC 3339 timestamp when environment was last updated

  - `scope: optional "organization" or "account"`

    The visibility scope for this environment. 'organization' means visible to all accounts. 'account' means visible only to the owning account.

    - `"organization"`

    - `"account"`

### Errors

Any method can also return the general [HTTP errors](https://platform.claude.com/docs/en/api/errors?sdk=http).

Each code below is the value of `error.details.error_code` in the response body.

- `claude_code_key_creator_not_member` (HTTP status 400)

  The API key belongs to the Claude Code workspace, and the user who created it is no longer a member of the organization or of that workspace.

- `organization_on_hold` (HTTP status 400)

  Anthropic has disabled the organization for trust and safety reasons. An organization disabled for any other reason, such as billing, does not get this code. `appeal_url`, when present, is where the organization can appeal.

### Example

```bash
curl https://api.anthropic.com/v1/environments/$ENVIRONMENT_ID \
    -H 'anthropic-version: 2026-10-21' \
    -H 'anthropic-beta: managed-agents-2026-04-01' \
    -H "Authorization: Bearer $ANTHROPIC_API_KEY"
```

#### Response (200)

```json
{
  "id": "env_011CZkZ9X2dpNyB7HsEFoRfW",
  "archived_at": null,
  "config": {
    "networking": {
      "allow_mcp_servers": false,
      "allow_package_managers": true,
      "allowed_hosts": [
        "api.example.com"
      ],
      "type": "limited"
    },
    "packages": {
      "apt": [],
      "cargo": [],
      "gem": [],
      "go": [],
      "npm": [],
      "pip": [
        "pandas",
        "numpy"
      ],
      "type": "packages"
    },
    "type": "cloud"
  },
  "created_at": "2026-03-15T10:00:00Z",
  "description": "Python environment with data-analysis packages.",
  "metadata": {},
  "name": "python-data-analysis",
  "type": "environment",
  "updated_at": "2026-03-15T10:00:00Z",
  "scope": "organization"
}
```

### Example (Claude Platform on AWS)

```bash
curl https://aws-external-anthropic.$AWS_REGION.api.aws/v1/environments/$ENVIRONMENT_ID \
    -H 'anthropic-version: 2026-10-21' \
    -H 'anthropic-beta: managed-agents-2026-04-01' \
    --aws-sigv4 "aws:amz:$AWS_REGION:aws-external-anthropic" \
    --user "$AWS_ACCESS_KEY_ID:$AWS_SECRET_ACCESS_KEY" \
    -H "x-amz-security-token: $AWS_SESSION_TOKEN" \
    -H "anthropic-workspace-id: $ANTHROPIC_AWS_WORKSPACE_ID"
```

### Example (Google Cloud, Anthropic managed)

```bash
curl https://claude.googleapis.com/v1/projects/$ANTHROPIC_GOOGLE_CLOUD_PROJECT/locations/global/workspaces/$ANTHROPIC_GOOGLE_CLOUD_WORKSPACE_ID/invoke/v1/environments/$ENVIRONMENT_ID \
    -H 'anthropic-version: 2026-10-21' \
    -H 'anthropic-beta: managed-agents-2026-04-01' \
    -H "Authorization: Bearer $(gcloud auth application-default print-access-token)"
```

## Update Environment

**POST** `/v1/environments/{environment_id}`

Update an existing environment's configuration.

### Path parameters

- `environment_id: string`

### Headers

- `"anthropic-version": optional string`

  The version of the Claude API you want to use.

  Read more about versioning and our version history [here](https://platform.claude.com/docs/en/api/versioning?sdk=http).

- `"anthropic-beta": optional array of AnthropicBeta`

  Optional header to specify the beta version(s) you want to use.

  - `string`

  - `"computer-use-2024-10-22"`

  - `"computer-use-2025-01-24"`

  - `"output-128k-2025-02-19"`

  - `"mcp-client-2025-04-04"`

  - `"mcp-client-2025-11-20"`

  - `"dev-full-thinking-2025-05-14"`

  - `"interleaved-thinking-2025-05-14"`

  - `"code-execution-2025-05-22"`

  - `"context-1m-2025-08-07"`

  - `"context-management-2025-06-27"`

  - `"model-context-window-exceeded-2025-08-26"`

  - `"fast-mode-2026-02-01"`

  - `"output-300k-2026-03-24"`

  - `"user-profiles-2026-03-24"`

  - `"user-profiles-2026-08-18"`

  - `"user-profiles-2026-09-04"`

  - `"advisor-tool-2026-03-01"`

  - `"managed-agents-2026-04-01"`

  - `"dreaming-2026-04-21"`

  - `"thinking-token-count-2026-05-13"`

  - `"server-side-fallback-2026-06-01"`

  - `"server-side-fallback-2026-07-01"`

  - `"fallback-credit-2026-06-01"`

  - `"fallback-credit-2026-07-01"`

  - `"agent-memory-2026-07-22"`

  - `"mid-conversation-tool-changes-2026-07-01"`

  - `"compact-2026-01-12"`

  - `"computer-use-2025-11-24"`

  - `"mcp-tunnels-2026-06-22"`

  - `"structured-outputs-2025-11-13"`

  - `"task-budgets-2026-03-13"`

  - `"thinking-display-updates-2026-08-18"`

  - `"mid-conversation-output-config-2026-07-01"`

  - `"thinking-binding-controls-2026-08-01"`

  - `"mid-conversation-system-clear-at-2026-08-21"`

  - `"compact-2026-09-04"`

  - `"inline-tools-2026-09-15"`

  - `"mcp-client-2026-09-15"`

  - `"ce-plugins-2026-09-01"`

  - `"spend-limit-reads-2026-09-26"`

  - `"telemetry-destinations-2026-08-11"`

  - `"webhooks-2026-10-07"`

  - `"admin-user-sign-out-2026-10-08"`

  - `"message-threads-2026-08-12"`

  - `"analytics-usage-cost-2026-08-24"`

  - `"experimental-claude-tag-2026-10-21"`

  - `"admin-ip-allowlist-2026-10-22"`

  - `"ce-claude-code-managed-settings-2026-10-06"`

  - `"ce-connectors-2026-09-16"`

  - `"ce-project-tags-2026-10-09"`

  - `"efs-2026-10-01"`

  - `"google-managed-data-controls-2026-09-01"`

  - `"mcp-client-2026-11-21"`

  - `"platform-efs-attestation-2026-11-05"`

  - `"resumption-2026-10-08"`

  - `"thinking-display-titles-2026-12-01"`

  - `"user-profiles-billing-2026-10-01"`

- `"anthropic-workspace-id": optional string`

  Optional header to select the Workspace for this request. The value is a Workspace ID (for example, `wrkspc_011CZkZaBF1tNoB5wlCeusgy`).

  Only needed for credentials that can act on more than one Workspace. A credential that belongs to a specific Workspace may omit it; if sent, it must match that Workspace.

### Body parameters

- `config: optional BetaCloudConfigParams or BetaSelfHostedConfigParams or null`

  Updated environment configuration

  - `BetaCloudConfigParams object`

    Request params for `cloud` environment configuration.

    Fields default to null; on update, omitted fields preserve the
    existing value.

    - `type: "cloud"`

      Environment type

    - `networking: optional BetaUnrestrictedNetwork or BetaLimitedNetworkParams or null`

      Network configuration policy. Omit on update to preserve the existing value.

      - `BetaUnrestrictedNetwork object`

        Unrestricted network access.

        - `type: "unrestricted"`

          Network policy type

      - `BetaLimitedNetworkParams object`

        Limited network request params.

        Fields default to null; on update, omitted fields preserve the
        existing value.

        - `type: "limited"`

          Network policy type

        - `allow_mcp_servers: optional boolean or null`

          Permits outbound access to MCP server endpoints configured on the agent, beyond those listed in the `allowed_hosts` array. Defaults to `false`.

        - `allow_package_managers: optional boolean or null`

          Permits outbound access to public package registries (PyPI, npm, etc.) beyond those listed in the `allowed_hosts` array. Defaults to `false` on creation. Must be `true` when `packages` are specified.

        - `allowed_hosts: optional array of string or null`

          Specifies domains the container can reach.

    - `packages: optional BetaPackagesParams or null`

      Package manager configuration. Under `limited` networking, requires `networking.allow_package_managers` to be `true`. Omit on update to preserve the existing value.

      - `type: optional "packages"`

        Package configuration type

        default: packages

      - `apt: optional array of string or null`

        Ubuntu/Debian packages to install

      - `cargo: optional array of string or null`

        Rust packages to install

      - `gem: optional array of string or null`

        Ruby packages to install

      - `go: optional array of string or null`

        Go packages to install

      - `npm: optional array of string or null`

        Node.js packages to install

      - `pip: optional array of string or null`

        Python packages to install

  - `BetaSelfHostedConfigParams object`

    Request params for `self_hosted` environment configuration.

    - `type: "self_hosted"`

      Environment type

- `description: optional string or null`

  Updated description of the environment. Omit to preserve; null clears to null; an empty string is stored as an empty string.

  maxLength: 1024

- `metadata: optional map[string]`

  User-provided metadata key-value pairs. Set a value to null or empty string to delete the key.

- `name: optional string or null`

  Updated name for the environment

  minLength: 1, maxLength: 256

- `scope: optional "organization" or "account" or null`

  The visibility scope for this environment. 'organization' makes the environment visible to all accounts. 'account' restricts visibility to the owning account only.

  - `"organization"`

  - `"account"`

### Returns

- `BetaEnvironment object`

  Unified Environment resource for both cloud and self-hosted environments.

  - `type: "environment"`

    The type of object (always 'environment')

    default: environment

  - `id: string`

    Environment identifier (e.g., 'env_...')

  - `archived_at: string or null`

    RFC 3339 timestamp when environment was archived, or null if not archived

  - `config: BetaCloudConfig or BetaSelfHostedConfig`

    Environment configuration (either Anthropic Cloud or self-hosted)

    - `BetaCloudConfig object`

      `cloud` environment configuration.

      - `type: "cloud"`

        Environment type

      - `networking: BetaUnrestrictedNetwork or BetaLimitedNetwork`

        Network configuration policy.

        - `BetaUnrestrictedNetwork object`

          Unrestricted network access.

          - `type: "unrestricted"`

            Network policy type

        - `BetaLimitedNetwork object`

          Limited network access.

          - `type: "limited"`

            Network policy type

          - `allow_mcp_servers: boolean`

            Permits outbound access to MCP server endpoints configured on the agent, beyond those listed in the `allowed_hosts` array.

          - `allow_package_managers: boolean`

            Permits outbound access to public package registries (PyPI, npm, etc.) beyond those listed in the `allowed_hosts` array.

          - `allowed_hosts: array of string`

            Specifies domains the container can reach.

      - `packages: BetaPackages`

        Package manager configuration.

        - `type: optional "packages"`

          Package configuration type

          default: packages

        - `apt: array of string`

          Ubuntu/Debian packages to install

        - `cargo: array of string`

          Rust packages to install

        - `gem: array of string`

          Ruby packages to install

        - `go: array of string`

          Go packages to install

        - `npm: array of string`

          Node.js packages to install

        - `pip: array of string`

          Python packages to install

    - `BetaSelfHostedConfig object`

      Configuration for self-hosted environments.

      - `type: "self_hosted"`

        Environment type

  - `created_at: string`

    RFC 3339 timestamp when environment was created

  - `description: string or null`

    User-provided description for the environment; null when unset

  - `metadata: map[string]`

    User-provided metadata key-value pairs

  - `name: string`

    Human-readable name for the environment

  - `updated_at: string`

    RFC 3339 timestamp when environment was last updated

  - `scope: optional "organization" or "account"`

    The visibility scope for this environment. 'organization' means visible to all accounts. 'account' means visible only to the owning account.

    - `"organization"`

    - `"account"`

### Errors

Any method can also return the general [HTTP errors](https://platform.claude.com/docs/en/api/errors?sdk=http).

Each code below is the value of `error.details.error_code` in the response body.

- `claude_code_key_creator_not_member` (HTTP status 400)

  The API key belongs to the Claude Code workspace, and the user who created it is no longer a member of the organization or of that workspace.

- `environment_archived` (HTTP status 400)

  The environment is archived, so it cannot be updated.

- `invalid_config_type_change` (HTTP status 400)

  `config.type` differs from the environment's stored type, which cannot change after creation.

- `organization_on_hold` (HTTP status 400)

  Anthropic has disabled the organization for trust and safety reasons. An organization disabled for any other reason, such as billing, does not get this code. `appeal_url`, when present, is where the organization can appeal.

- `environment_update_disabled` (HTTP status 403)

  Anthropic has turned off updating environments for this organization. Existing environments still work as they are.

### Example

```bash
curl https://api.anthropic.com/v1/environments/$ENVIRONMENT_ID \
    -H 'Content-Type: application/json' \
    -H 'anthropic-version: 2026-10-21' \
    -H 'anthropic-beta: managed-agents-2026-04-01' \
    -H "Authorization: Bearer $ANTHROPIC_API_KEY" \
    -d '{
          "description": "Python environment with data-analysis packages."
        }'
```

#### Response (200)

```json
{
  "id": "env_011CZkZ9X2dpNyB7HsEFoRfW",
  "archived_at": null,
  "config": {
    "networking": {
      "allow_mcp_servers": false,
      "allow_package_managers": true,
      "allowed_hosts": [
        "api.example.com"
      ],
      "type": "limited"
    },
    "packages": {
      "apt": [],
      "cargo": [],
      "gem": [],
      "go": [],
      "npm": [],
      "pip": [
        "pandas",
        "numpy"
      ],
      "type": "packages"
    },
    "type": "cloud"
  },
  "created_at": "2026-03-15T10:00:00Z",
  "description": "Python environment with data-analysis packages.",
  "metadata": {},
  "name": "python-data-analysis",
  "type": "environment",
  "updated_at": "2026-03-15T10:00:00Z",
  "scope": "organization"
}
```

### Example (Claude Platform on AWS)

```bash
curl https://aws-external-anthropic.$AWS_REGION.api.aws/v1/environments/$ENVIRONMENT_ID \
    -H 'Content-Type: application/json' \
    -H 'anthropic-version: 2026-10-21' \
    -H 'anthropic-beta: managed-agents-2026-04-01' \
    --aws-sigv4 "aws:amz:$AWS_REGION:aws-external-anthropic" \
    --user "$AWS_ACCESS_KEY_ID:$AWS_SECRET_ACCESS_KEY" \
    -H "x-amz-security-token: $AWS_SESSION_TOKEN" \
    -H "anthropic-workspace-id: $ANTHROPIC_AWS_WORKSPACE_ID" \
    -d '{
          "description": "Python environment with data-analysis packages."
        }'
```

### Example (Google Cloud, Anthropic managed)

```bash
curl https://claude.googleapis.com/v1/projects/$ANTHROPIC_GOOGLE_CLOUD_PROJECT/locations/global/workspaces/$ANTHROPIC_GOOGLE_CLOUD_WORKSPACE_ID/invoke/v1/environments/$ENVIRONMENT_ID \
    -H 'Content-Type: application/json' \
    -H 'anthropic-version: 2026-10-21' \
    -H 'anthropic-beta: managed-agents-2026-04-01' \
    -H "Authorization: Bearer $(gcloud auth application-default print-access-token)" \
    -d '{
          "description": "Python environment with data-analysis packages."
        }'
```

## Delete Environment

**DELETE** `/v1/environments/{environment_id}`

Delete an environment by ID. Returns a confirmation of the deletion.

### Path parameters

- `environment_id: string`

### Headers

- `"anthropic-version": optional string`

  The version of the Claude API you want to use.

  Read more about versioning and our version history [here](https://platform.claude.com/docs/en/api/versioning?sdk=http).

- `"anthropic-beta": optional array of AnthropicBeta`

  Optional header to specify the beta version(s) you want to use.

  - `string`

  - `"computer-use-2024-10-22"`

  - `"computer-use-2025-01-24"`

  - `"output-128k-2025-02-19"`

  - `"mcp-client-2025-04-04"`

  - `"mcp-client-2025-11-20"`

  - `"dev-full-thinking-2025-05-14"`

  - `"interleaved-thinking-2025-05-14"`

  - `"code-execution-2025-05-22"`

  - `"context-1m-2025-08-07"`

  - `"context-management-2025-06-27"`

  - `"model-context-window-exceeded-2025-08-26"`

  - `"fast-mode-2026-02-01"`

  - `"output-300k-2026-03-24"`

  - `"user-profiles-2026-03-24"`

  - `"user-profiles-2026-08-18"`

  - `"user-profiles-2026-09-04"`

  - `"advisor-tool-2026-03-01"`

  - `"managed-agents-2026-04-01"`

  - `"dreaming-2026-04-21"`

  - `"thinking-token-count-2026-05-13"`

  - `"server-side-fallback-2026-06-01"`

  - `"server-side-fallback-2026-07-01"`

  - `"fallback-credit-2026-06-01"`

  - `"fallback-credit-2026-07-01"`

  - `"agent-memory-2026-07-22"`

  - `"mid-conversation-tool-changes-2026-07-01"`

  - `"compact-2026-01-12"`

  - `"computer-use-2025-11-24"`

  - `"mcp-tunnels-2026-06-22"`

  - `"structured-outputs-2025-11-13"`

  - `"task-budgets-2026-03-13"`

  - `"thinking-display-updates-2026-08-18"`

  - `"mid-conversation-output-config-2026-07-01"`

  - `"thinking-binding-controls-2026-08-01"`

  - `"mid-conversation-system-clear-at-2026-08-21"`

  - `"compact-2026-09-04"`

  - `"inline-tools-2026-09-15"`

  - `"mcp-client-2026-09-15"`

  - `"ce-plugins-2026-09-01"`

  - `"spend-limit-reads-2026-09-26"`

  - `"telemetry-destinations-2026-08-11"`

  - `"webhooks-2026-10-07"`

  - `"admin-user-sign-out-2026-10-08"`

  - `"message-threads-2026-08-12"`

  - `"analytics-usage-cost-2026-08-24"`

  - `"experimental-claude-tag-2026-10-21"`

  - `"admin-ip-allowlist-2026-10-22"`

  - `"ce-claude-code-managed-settings-2026-10-06"`

  - `"ce-connectors-2026-09-16"`

  - `"ce-project-tags-2026-10-09"`

  - `"efs-2026-10-01"`

  - `"google-managed-data-controls-2026-09-01"`

  - `"mcp-client-2026-11-21"`

  - `"platform-efs-attestation-2026-11-05"`

  - `"resumption-2026-10-08"`

  - `"thinking-display-titles-2026-12-01"`

  - `"user-profiles-billing-2026-10-01"`

- `"anthropic-workspace-id": optional string`

  Optional header to select the Workspace for this request. The value is a Workspace ID (for example, `wrkspc_011CZkZaBF1tNoB5wlCeusgy`).

  Only needed for credentials that can act on more than one Workspace. A credential that belongs to a specific Workspace may omit it; if sent, it must match that Workspace.

### Returns

- `BetaEnvironmentDeleteResponse object`

  Response after deleting an environment.

  - `type: "environment_deleted"`

    The type of response

    default: environment_deleted

  - `environment_id: string`

    Environment identifier

  - `id: string`

    **Deprecated**: Use `environment_id` instead; `id` always has the same value.

    Environment identifier

### Errors

Any method can also return the general [HTTP errors](https://platform.claude.com/docs/en/api/errors?sdk=http).

Each code below is the value of `error.details.error_code` in the response body.

- `claude_code_key_creator_not_member` (HTTP status 400)

  The API key belongs to the Claude Code workspace, and the user who created it is no longer a member of the organization or of that workspace.

- `organization_on_hold` (HTTP status 400)

  Anthropic has disabled the organization for trust and safety reasons. An organization disabled for any other reason, such as billing, does not get this code. `appeal_url`, when present, is where the organization can appeal.

### Example

```bash
curl https://api.anthropic.com/v1/environments/$ENVIRONMENT_ID \
    -X DELETE \
    -H 'anthropic-version: 2026-10-21' \
    -H 'anthropic-beta: managed-agents-2026-04-01' \
    -H "Authorization: Bearer $ANTHROPIC_API_KEY"
```

#### Response (200)

```json
{
  "id": "env_011CZkZ9X2dpNyB7HsEFoRfW",
  "environment_id": "env_011CZkZ9X2dpNyB7HsEFoRfW",
  "type": "environment_deleted"
}
```

### Example (Claude Platform on AWS)

```bash
curl https://aws-external-anthropic.$AWS_REGION.api.aws/v1/environments/$ENVIRONMENT_ID \
    -X DELETE \
    -H 'anthropic-version: 2026-10-21' \
    -H 'anthropic-beta: managed-agents-2026-04-01' \
    --aws-sigv4 "aws:amz:$AWS_REGION:aws-external-anthropic" \
    --user "$AWS_ACCESS_KEY_ID:$AWS_SECRET_ACCESS_KEY" \
    -H "x-amz-security-token: $AWS_SESSION_TOKEN" \
    -H "anthropic-workspace-id: $ANTHROPIC_AWS_WORKSPACE_ID"
```

### Example (Google Cloud, Anthropic managed)

```bash
curl https://claude.googleapis.com/v1/projects/$ANTHROPIC_GOOGLE_CLOUD_PROJECT/locations/global/workspaces/$ANTHROPIC_GOOGLE_CLOUD_WORKSPACE_ID/invoke/v1/environments/$ENVIRONMENT_ID \
    -X DELETE \
    -H 'anthropic-version: 2026-10-21' \
    -H 'anthropic-beta: managed-agents-2026-04-01' \
    -H "Authorization: Bearer $(gcloud auth application-default print-access-token)"
```

## Archive Environment

**POST** `/v1/environments/{environment_id}/archive`

Archive an environment by ID. Archived environments cannot be used to create new sessions.

### Path parameters

- `environment_id: string`

### Headers

- `"anthropic-version": optional string`

  The version of the Claude API you want to use.

  Read more about versioning and our version history [here](https://platform.claude.com/docs/en/api/versioning?sdk=http).

- `"anthropic-beta": optional array of AnthropicBeta`

  Optional header to specify the beta version(s) you want to use.

  - `string`

  - `"computer-use-2024-10-22"`

  - `"computer-use-2025-01-24"`

  - `"output-128k-2025-02-19"`

  - `"mcp-client-2025-04-04"`

  - `"mcp-client-2025-11-20"`

  - `"dev-full-thinking-2025-05-14"`

  - `"interleaved-thinking-2025-05-14"`

  - `"code-execution-2025-05-22"`

  - `"context-1m-2025-08-07"`

  - `"context-management-2025-06-27"`

  - `"model-context-window-exceeded-2025-08-26"`

  - `"fast-mode-2026-02-01"`

  - `"output-300k-2026-03-24"`

  - `"user-profiles-2026-03-24"`

  - `"user-profiles-2026-08-18"`

  - `"user-profiles-2026-09-04"`

  - `"advisor-tool-2026-03-01"`

  - `"managed-agents-2026-04-01"`

  - `"dreaming-2026-04-21"`

  - `"thinking-token-count-2026-05-13"`

  - `"server-side-fallback-2026-06-01"`

  - `"server-side-fallback-2026-07-01"`

  - `"fallback-credit-2026-06-01"`

  - `"fallback-credit-2026-07-01"`

  - `"agent-memory-2026-07-22"`

  - `"mid-conversation-tool-changes-2026-07-01"`

  - `"compact-2026-01-12"`

  - `"computer-use-2025-11-24"`

  - `"mcp-tunnels-2026-06-22"`

  - `"structured-outputs-2025-11-13"`

  - `"task-budgets-2026-03-13"`

  - `"thinking-display-updates-2026-08-18"`

  - `"mid-conversation-output-config-2026-07-01"`

  - `"thinking-binding-controls-2026-08-01"`

  - `"mid-conversation-system-clear-at-2026-08-21"`

  - `"compact-2026-09-04"`

  - `"inline-tools-2026-09-15"`

  - `"mcp-client-2026-09-15"`

  - `"ce-plugins-2026-09-01"`

  - `"spend-limit-reads-2026-09-26"`

  - `"telemetry-destinations-2026-08-11"`

  - `"webhooks-2026-10-07"`

  - `"admin-user-sign-out-2026-10-08"`

  - `"message-threads-2026-08-12"`

  - `"analytics-usage-cost-2026-08-24"`

  - `"experimental-claude-tag-2026-10-21"`

  - `"admin-ip-allowlist-2026-10-22"`

  - `"ce-claude-code-managed-settings-2026-10-06"`

  - `"ce-connectors-2026-09-16"`

  - `"ce-project-tags-2026-10-09"`

  - `"efs-2026-10-01"`

  - `"google-managed-data-controls-2026-09-01"`

  - `"mcp-client-2026-11-21"`

  - `"platform-efs-attestation-2026-11-05"`

  - `"resumption-2026-10-08"`

  - `"thinking-display-titles-2026-12-01"`

  - `"user-profiles-billing-2026-10-01"`

- `"anthropic-workspace-id": optional string`

  Optional header to select the Workspace for this request. The value is a Workspace ID (for example, `wrkspc_011CZkZaBF1tNoB5wlCeusgy`).

  Only needed for credentials that can act on more than one Workspace. A credential that belongs to a specific Workspace may omit it; if sent, it must match that Workspace.

### Returns

- `BetaEnvironment object`

  Unified Environment resource for both cloud and self-hosted environments.

  - `type: "environment"`

    The type of object (always 'environment')

    default: environment

  - `id: string`

    Environment identifier (e.g., 'env_...')

  - `archived_at: string or null`

    RFC 3339 timestamp when environment was archived, or null if not archived

  - `config: BetaCloudConfig or BetaSelfHostedConfig`

    Environment configuration (either Anthropic Cloud or self-hosted)

    - `BetaCloudConfig object`

      `cloud` environment configuration.

      - `type: "cloud"`

        Environment type

      - `networking: BetaUnrestrictedNetwork or BetaLimitedNetwork`

        Network configuration policy.

        - `BetaUnrestrictedNetwork object`

          Unrestricted network access.

          - `type: "unrestricted"`

            Network policy type

        - `BetaLimitedNetwork object`

          Limited network access.

          - `type: "limited"`

            Network policy type

          - `allow_mcp_servers: boolean`

            Permits outbound access to MCP server endpoints configured on the agent, beyond those listed in the `allowed_hosts` array.

          - `allow_package_managers: boolean`

            Permits outbound access to public package registries (PyPI, npm, etc.) beyond those listed in the `allowed_hosts` array.

          - `allowed_hosts: array of string`

            Specifies domains the container can reach.

      - `packages: BetaPackages`

        Package manager configuration.

        - `type: optional "packages"`

          Package configuration type

          default: packages

        - `apt: array of string`

          Ubuntu/Debian packages to install

        - `cargo: array of string`

          Rust packages to install

        - `gem: array of string`

          Ruby packages to install

        - `go: array of string`

          Go packages to install

        - `npm: array of string`

          Node.js packages to install

        - `pip: array of string`

          Python packages to install

    - `BetaSelfHostedConfig object`

      Configuration for self-hosted environments.

      - `type: "self_hosted"`

        Environment type

  - `created_at: string`

    RFC 3339 timestamp when environment was created

  - `description: string or null`

    User-provided description for the environment; null when unset

  - `metadata: map[string]`

    User-provided metadata key-value pairs

  - `name: string`

    Human-readable name for the environment

  - `updated_at: string`

    RFC 3339 timestamp when environment was last updated

  - `scope: optional "organization" or "account"`

    The visibility scope for this environment. 'organization' means visible to all accounts. 'account' means visible only to the owning account.

    - `"organization"`

    - `"account"`

### Errors

Any method can also return the general [HTTP errors](https://platform.claude.com/docs/en/api/errors?sdk=http).

Each code below is the value of `error.details.error_code` in the response body.

- `claude_code_key_creator_not_member` (HTTP status 400)

  The API key belongs to the Claude Code workspace, and the user who created it is no longer a member of the organization or of that workspace.

- `organization_on_hold` (HTTP status 400)

  Anthropic has disabled the organization for trust and safety reasons. An organization disabled for any other reason, such as billing, does not get this code. `appeal_url`, when present, is where the organization can appeal.

### Example

```bash
curl https://api.anthropic.com/v1/environments/$ENVIRONMENT_ID/archive \
    -X POST \
    -H 'Content-Length: 0' \
    -H 'anthropic-version: 2026-10-21' \
    -H 'anthropic-beta: managed-agents-2026-04-01' \
    -H "Authorization: Bearer $ANTHROPIC_API_KEY"
```

#### Response (200)

```json
{
  "id": "env_011CZkZ9X2dpNyB7HsEFoRfW",
  "archived_at": null,
  "config": {
    "networking": {
      "allow_mcp_servers": false,
      "allow_package_managers": true,
      "allowed_hosts": [
        "api.example.com"
      ],
      "type": "limited"
    },
    "packages": {
      "apt": [],
      "cargo": [],
      "gem": [],
      "go": [],
      "npm": [],
      "pip": [
        "pandas",
        "numpy"
      ],
      "type": "packages"
    },
    "type": "cloud"
  },
  "created_at": "2026-03-15T10:00:00Z",
  "description": "Python environment with data-analysis packages.",
  "metadata": {},
  "name": "python-data-analysis",
  "type": "environment",
  "updated_at": "2026-03-15T10:00:00Z",
  "scope": "organization"
}
```

### Example (Claude Platform on AWS)

```bash
curl https://aws-external-anthropic.$AWS_REGION.api.aws/v1/environments/$ENVIRONMENT_ID/archive \
    -X POST \
    -H 'anthropic-version: 2026-10-21' \
    -H 'anthropic-beta: managed-agents-2026-04-01' \
    --aws-sigv4 "aws:amz:$AWS_REGION:aws-external-anthropic" \
    --user "$AWS_ACCESS_KEY_ID:$AWS_SECRET_ACCESS_KEY" \
    -H "x-amz-security-token: $AWS_SESSION_TOKEN" \
    -H "anthropic-workspace-id: $ANTHROPIC_AWS_WORKSPACE_ID"
```

### Example (Google Cloud, Anthropic managed)

```bash
curl https://claude.googleapis.com/v1/projects/$ANTHROPIC_GOOGLE_CLOUD_PROJECT/locations/global/workspaces/$ANTHROPIC_GOOGLE_CLOUD_WORKSPACE_ID/invoke/v1/environments/$ENVIRONMENT_ID/archive \
    -X POST \
    -H 'Content-Length: 0' \
    -H 'anthropic-version: 2026-10-21' \
    -H 'anthropic-beta: managed-agents-2026-04-01' \
    -H "Authorization: Bearer $(gcloud auth application-default print-access-token)"
```

## Domain types

### Beta Cloud Config

- `BetaCloudConfig object`

  `cloud` environment configuration.

  - `type: "cloud"`

    Environment type

  - `networking: BetaUnrestrictedNetwork or BetaLimitedNetwork`

    Network configuration policy.

    - `BetaUnrestrictedNetwork object`

      Unrestricted network access.

      - `type: "unrestricted"`

        Network policy type

    - `BetaLimitedNetwork object`

      Limited network access.

      - `type: "limited"`

        Network policy type

      - `allow_mcp_servers: boolean`

        Permits outbound access to MCP server endpoints configured on the agent, beyond those listed in the `allowed_hosts` array.

      - `allow_package_managers: boolean`

        Permits outbound access to public package registries (PyPI, npm, etc.) beyond those listed in the `allowed_hosts` array.

      - `allowed_hosts: array of string`

        Specifies domains the container can reach.

  - `packages: BetaPackages`

    Package manager configuration.

    - `type: optional "packages"`

      Package configuration type

      default: packages

    - `apt: array of string`

      Ubuntu/Debian packages to install

    - `cargo: array of string`

      Rust packages to install

    - `gem: array of string`

      Ruby packages to install

    - `go: array of string`

      Go packages to install

    - `npm: array of string`

      Node.js packages to install

    - `pip: array of string`

      Python packages to install

### Beta Cloud Config Params

- `BetaCloudConfigParams object`

  Request params for `cloud` environment configuration.

  Fields default to null; on update, omitted fields preserve the
  existing value.

  - `type: "cloud"`

    Environment type

  - `networking: optional BetaUnrestrictedNetwork or BetaLimitedNetworkParams or null`

    Network configuration policy. Omit on update to preserve the existing value.

    - `BetaUnrestrictedNetwork object`

      Unrestricted network access.

      - `type: "unrestricted"`

        Network policy type

    - `BetaLimitedNetworkParams object`

      Limited network request params.

      Fields default to null; on update, omitted fields preserve the
      existing value.

      - `type: "limited"`

        Network policy type

      - `allow_mcp_servers: optional boolean or null`

        Permits outbound access to MCP server endpoints configured on the agent, beyond those listed in the `allowed_hosts` array. Defaults to `false`.

      - `allow_package_managers: optional boolean or null`

        Permits outbound access to public package registries (PyPI, npm, etc.) beyond those listed in the `allowed_hosts` array. Defaults to `false` on creation. Must be `true` when `packages` are specified.

      - `allowed_hosts: optional array of string or null`

        Specifies domains the container can reach.

  - `packages: optional BetaPackagesParams or null`

    Package manager configuration. Under `limited` networking, requires `networking.allow_package_managers` to be `true`. Omit on update to preserve the existing value.

    - `type: optional "packages"`

      Package configuration type

      default: packages

    - `apt: optional array of string or null`

      Ubuntu/Debian packages to install

    - `cargo: optional array of string or null`

      Rust packages to install

    - `gem: optional array of string or null`

      Ruby packages to install

    - `go: optional array of string or null`

      Go packages to install

    - `npm: optional array of string or null`

      Node.js packages to install

    - `pip: optional array of string or null`

      Python packages to install

### Beta Environment

- `BetaEnvironment object`

  Unified Environment resource for both cloud and self-hosted environments.

  - `type: "environment"`

    The type of object (always 'environment')

    default: environment

  - `id: string`

    Environment identifier (e.g., 'env_...')

  - `archived_at: string or null`

    RFC 3339 timestamp when environment was archived, or null if not archived

  - `config: BetaCloudConfig or BetaSelfHostedConfig`

    Environment configuration (either Anthropic Cloud or self-hosted)

    - `BetaCloudConfig object`

      `cloud` environment configuration.

      - `type: "cloud"`

        Environment type

      - `networking: BetaUnrestrictedNetwork or BetaLimitedNetwork`

        Network configuration policy.

        - `BetaUnrestrictedNetwork object`

          Unrestricted network access.

          - `type: "unrestricted"`

            Network policy type

        - `BetaLimitedNetwork object`

          Limited network access.

          - `type: "limited"`

            Network policy type

          - `allow_mcp_servers: boolean`

            Permits outbound access to MCP server endpoints configured on the agent, beyond those listed in the `allowed_hosts` array.

          - `allow_package_managers: boolean`

            Permits outbound access to public package registries (PyPI, npm, etc.) beyond those listed in the `allowed_hosts` array.

          - `allowed_hosts: array of string`

            Specifies domains the container can reach.

      - `packages: BetaPackages`

        Package manager configuration.

        - `type: optional "packages"`

          Package configuration type

          default: packages

        - `apt: array of string`

          Ubuntu/Debian packages to install

        - `cargo: array of string`

          Rust packages to install

        - `gem: array of string`

          Ruby packages to install

        - `go: array of string`

          Go packages to install

        - `npm: array of string`

          Node.js packages to install

        - `pip: array of string`

          Python packages to install

    - `BetaSelfHostedConfig object`

      Configuration for self-hosted environments.

      - `type: "self_hosted"`

        Environment type

  - `created_at: string`

    RFC 3339 timestamp when environment was created

  - `description: string or null`

    User-provided description for the environment; null when unset

  - `metadata: map[string]`

    User-provided metadata key-value pairs

  - `name: string`

    Human-readable name for the environment

  - `updated_at: string`

    RFC 3339 timestamp when environment was last updated

  - `scope: optional "organization" or "account"`

    The visibility scope for this environment. 'organization' means visible to all accounts. 'account' means visible only to the owning account.

    - `"organization"`

    - `"account"`

### Beta Environment Archived Error Details

- `BetaEnvironmentArchivedErrorDetails object`

  - `error_code: "environment_archived"`

### Beta Environment Create Disabled Error Details

- `BetaEnvironmentCreateDisabledErrorDetails object`

  - `error_code: "environment_create_disabled"`

### Beta Environment Delete Response

- `BetaEnvironmentDeleteResponse object`

  Response after deleting an environment.

  - `type: "environment_deleted"`

    The type of response

    default: environment_deleted

  - `environment_id: string`

    Environment identifier

  - `id: string`

    **Deprecated**: Use `environment_id` instead; `id` always has the same value.

    Environment identifier

### Beta Environment Not Found Error Details

- `BetaEnvironmentNotFoundErrorDetails object`

  - `error_code: "environment_not_found"`

### Beta Environment Update Disabled Error Details

- `BetaEnvironmentUpdateDisabledErrorDetails object`

  - `error_code: "environment_update_disabled"`

### Beta Invalid Config Type Change Error Details

- `BetaInvalidConfigTypeChangeErrorDetails object`

  - `error_code: "invalid_config_type_change"`

### Beta Invalid Metadata Error Details

- `BetaInvalidMetadataErrorDetails object`

  - `error_code: "invalid_metadata"`

### Beta Limited Network

- `BetaLimitedNetwork object`

  Limited network access.

  - `type: "limited"`

    Network policy type

  - `allow_mcp_servers: boolean`

    Permits outbound access to MCP server endpoints configured on the agent, beyond those listed in the `allowed_hosts` array.

  - `allow_package_managers: boolean`

    Permits outbound access to public package registries (PyPI, npm, etc.) beyond those listed in the `allowed_hosts` array.

  - `allowed_hosts: array of string`

    Specifies domains the container can reach.

### Beta Limited Network Params

- `BetaLimitedNetworkParams object`

  Limited network request params.

  Fields default to null; on update, omitted fields preserve the
  existing value.

  - `type: "limited"`

    Network policy type

  - `allow_mcp_servers: optional boolean or null`

    Permits outbound access to MCP server endpoints configured on the agent, beyond those listed in the `allowed_hosts` array. Defaults to `false`.

  - `allow_package_managers: optional boolean or null`

    Permits outbound access to public package registries (PyPI, npm, etc.) beyond those listed in the `allowed_hosts` array. Defaults to `false` on creation. Must be `true` when `packages` are specified.

  - `allowed_hosts: optional array of string or null`

    Specifies domains the container can reach.

### Beta Packages

- `BetaPackages object`

  Packages (and their versions) available in this environment.

  - `type: optional "packages"`

    Package configuration type

    default: packages

  - `apt: array of string`

    Ubuntu/Debian packages to install

  - `cargo: array of string`

    Rust packages to install

  - `gem: array of string`

    Ruby packages to install

  - `go: array of string`

    Go packages to install

  - `npm: array of string`

    Node.js packages to install

  - `pip: array of string`

    Python packages to install

### Beta Packages Params

- `BetaPackagesParams object`

  Specify packages (and optionally their versions) available in this environment.

  When versioning, use the version semantics relevant for the package manager, e.g. for `pip` use `package==1.0.0`. You are responsible for validating the package and version exist. Unversioned installs the latest.

  Under `limited` networking, requires `networking.allow_package_managers` to be `true`.

  - `type: optional "packages"`

    Package configuration type

    default: packages

  - `apt: optional array of string or null`

    Ubuntu/Debian packages to install

  - `cargo: optional array of string or null`

    Rust packages to install

  - `gem: optional array of string or null`

    Ruby packages to install

  - `go: optional array of string or null`

    Go packages to install

  - `npm: optional array of string or null`

    Node.js packages to install

  - `pip: optional array of string or null`

    Python packages to install

### Beta Self Hosted Config

- `BetaSelfHostedConfig object`

  Configuration for self-hosted environments.

  - `type: "self_hosted"`

    Environment type

### Beta Self Hosted Config Params

- `BetaSelfHostedConfigParams object`

  Request params for `self_hosted` environment configuration.

  - `type: "self_hosted"`

    Environment type

### Beta Unrestricted Network

- `BetaUnrestrictedNetwork object`

  Unrestricted network access.

  - `type: "unrestricted"`

    Network policy type

## Errors

### environment_archived

HTTP status 400

- `error_code: "environment_archived"`

  The environment is archived, so it cannot be updated.

  - `details: BetaEnvironmentArchivedErrorDetails`

    - `error_code: "environment_archived"`

### invalid_config_type_change

HTTP status 400

- `error_code: "invalid_config_type_change"`

  `config.type` differs from the environment's stored type, which cannot change after creation.

  - `details: BetaInvalidConfigTypeChangeErrorDetails`

    - `error_code: "invalid_config_type_change"`

### invalid_metadata

HTTP status 400

- `error_code: "invalid_metadata"`

  `metadata` has too many keys, a key or value that is too long, or a reserved key. The message names each problem.

  - `details: BetaInvalidMetadataErrorDetails`

    - `error_code: "invalid_metadata"`

### environment_create_disabled

HTTP status 403

- `error_code: "environment_create_disabled"`

  Anthropic has turned off creating environments for this organization. Existing environments still work.

  - `details: BetaEnvironmentCreateDisabledErrorDetails`

    - `error_code: "environment_create_disabled"`

### environment_update_disabled

HTTP status 403

- `error_code: "environment_update_disabled"`

  Anthropic has turned off updating environments for this organization. Existing environments still work as they are.

  - `details: BetaEnvironmentUpdateDisabledErrorDetails`

    - `error_code: "environment_update_disabled"`

### environment_not_found

HTTP status 404

- `error_code: "environment_not_found"`

  `settings.environment_id` names no Environment within the organization's reach.

  - `details: BetaEnvironmentNotFoundErrorDetails`

    - `error_code: "environment_not_found"`

## Environments › Work

### Get Work Item

**GET** `/v1/environments/{environment_id}/work/{work_id}`

Retrieve detailed information about a specific work item.

This endpoint accepts a Claude API key. It rejects the environment key and the work item's `secret`. On [Claude Platform on AWS](https://platform.claude.com/docs/en/build-with-claude/claude-platform-on-aws?sdk=http) or [Claude Models on Google Cloud (Anthropic managed)](https://platform.claude.com/docs/en/build-with-claude/claude-models-on-google-cloud/anthropic-managed?sdk=http), use that platform's credentials instead.

#### Path parameters

- `environment_id: string`

- `work_id: string`

#### Headers

- `"anthropic-version": optional string`

  The version of the Claude API you want to use.

  Read more about versioning and our version history [here](https://platform.claude.com/docs/en/api/versioning?sdk=http).

- `"anthropic-beta": optional array of AnthropicBeta`

  Optional header to specify the beta version(s) you want to use.

  - `string`

  - `"computer-use-2024-10-22"`

  - `"computer-use-2025-01-24"`

  - `"output-128k-2025-02-19"`

  - `"mcp-client-2025-04-04"`

  - `"mcp-client-2025-11-20"`

  - `"dev-full-thinking-2025-05-14"`

  - `"interleaved-thinking-2025-05-14"`

  - `"code-execution-2025-05-22"`

  - `"context-1m-2025-08-07"`

  - `"context-management-2025-06-27"`

  - `"model-context-window-exceeded-2025-08-26"`

  - `"fast-mode-2026-02-01"`

  - `"output-300k-2026-03-24"`

  - `"user-profiles-2026-03-24"`

  - `"user-profiles-2026-08-18"`

  - `"user-profiles-2026-09-04"`

  - `"advisor-tool-2026-03-01"`

  - `"managed-agents-2026-04-01"`

  - `"dreaming-2026-04-21"`

  - `"thinking-token-count-2026-05-13"`

  - `"server-side-fallback-2026-06-01"`

  - `"server-side-fallback-2026-07-01"`

  - `"fallback-credit-2026-06-01"`

  - `"fallback-credit-2026-07-01"`

  - `"agent-memory-2026-07-22"`

  - `"mid-conversation-tool-changes-2026-07-01"`

  - `"compact-2026-01-12"`

  - `"computer-use-2025-11-24"`

  - `"mcp-tunnels-2026-06-22"`

  - `"structured-outputs-2025-11-13"`

  - `"task-budgets-2026-03-13"`

  - `"thinking-display-updates-2026-08-18"`

  - `"mid-conversation-output-config-2026-07-01"`

  - `"thinking-binding-controls-2026-08-01"`

  - `"mid-conversation-system-clear-at-2026-08-21"`

  - `"compact-2026-09-04"`

  - `"inline-tools-2026-09-15"`

  - `"mcp-client-2026-09-15"`

  - `"ce-plugins-2026-09-01"`

  - `"spend-limit-reads-2026-09-26"`

  - `"telemetry-destinations-2026-08-11"`

  - `"webhooks-2026-10-07"`

  - `"admin-user-sign-out-2026-10-08"`

  - `"message-threads-2026-08-12"`

  - `"analytics-usage-cost-2026-08-24"`

  - `"experimental-claude-tag-2026-10-21"`

  - `"admin-ip-allowlist-2026-10-22"`

  - `"ce-claude-code-managed-settings-2026-10-06"`

  - `"ce-connectors-2026-09-16"`

  - `"ce-project-tags-2026-10-09"`

  - `"efs-2026-10-01"`

  - `"google-managed-data-controls-2026-09-01"`

  - `"mcp-client-2026-11-21"`

  - `"platform-efs-attestation-2026-11-05"`

  - `"resumption-2026-10-08"`

  - `"thinking-display-titles-2026-12-01"`

  - `"user-profiles-billing-2026-10-01"`

- `"anthropic-workspace-id": optional string`

  Optional header to select the Workspace for this request. The value is a Workspace ID (for example, `wrkspc_011CZkZaBF1tNoB5wlCeusgy`).

  Only needed for credentials that can act on more than one Workspace. A credential that belongs to a specific Workspace may omit it; if sent, it must match that Workspace.

#### Returns

- `BetaSelfHostedWork object`

  Work resource representing a unit of work in a self-hosted environment.

  Work items are queued when sessions are created or when long-dormant sessions
  receive new messages. The environment worker polls for work to execute in a
  self-hosted sandbox.

  - `type: "work"`

    The type of object (always 'work')

    default: work

  - `id: string`

    Work identifier (e.g., 'work_...')

  - `acknowledged_at: string or null`

    RFC 3339 timestamp when the work item was acknowledged and assigned to a self-hosted sandbox

  - `created_at: string`

    RFC 3339 timestamp when work was created

  - `data: BetaSessionWorkData`

    The actual work to be performed

    - `type: "session"`

      Type of work data

    - `id: string`

      Session identifier (e.g., 'session_...')

  - `environment_id: string`

    Environment identifier this work belongs to (e.g., `env_...`)

  - `latest_heartbeat_at: string or null`

    RFC 3339 timestamp of the most recent heartbeat

  - `metadata: map[string]`

    User-provided metadata key-value pairs associated with this work item

  - `secret: string or null`

    Credential payload used by the environment worker to execute this work item. May be populated when polling for work; null on all other retrieval paths.

  - `started_at: string or null`

    RFC 3339 timestamp when work execution started

  - `state: "queued" or "starting" or "active" or 2 more`

    Current state of the work item

    - `"queued"`

    - `"starting"`

    - `"active"`

    - `"stopping"`

    - `"stopped"`

  - `stop_requested_at: string or null`

    RFC 3339 timestamp when stop was requested

  - `stopped_at: string or null`

    RFC 3339 timestamp when work execution stopped

#### Errors

Any method can also return the general [HTTP errors](https://platform.claude.com/docs/en/api/errors?sdk=http).

Each code below is the value of `error.details.error_code` in the response body.

- `claude_code_key_creator_not_member` (HTTP status 400)

  The API key belongs to the Claude Code workspace, and the user who created it is no longer a member of the organization or of that workspace.

- `organization_on_hold` (HTTP status 400)

  Anthropic has disabled the organization for trust and safety reasons. An organization disabled for any other reason, such as billing, does not get this code. `appeal_url`, when present, is where the organization can appeal.

#### Example

```bash
curl https://api.anthropic.com/v1/environments/$ENVIRONMENT_ID/work/$WORK_ID \
    -H 'anthropic-version: 2026-10-21' \
    -H 'anthropic-beta: managed-agents-2026-04-01' \
    -H "Authorization: Bearer $ANTHROPIC_API_KEY"
```

##### Response (200)

```json
{
  "id": "id",
  "acknowledged_at": "acknowledged_at",
  "created_at": "created_at",
  "data": {
    "id": "id",
    "type": "session"
  },
  "environment_id": "environment_id",
  "latest_heartbeat_at": "latest_heartbeat_at",
  "metadata": {
    "foo": "string"
  },
  "secret": "secret",
  "started_at": "started_at",
  "state": "queued",
  "stop_requested_at": "stop_requested_at",
  "stopped_at": "stopped_at",
  "type": "work"
}
```

#### Example (Claude Platform on AWS)

```bash
curl https://aws-external-anthropic.$AWS_REGION.api.aws/v1/environments/$ENVIRONMENT_ID/work/$WORK_ID \
    -H 'anthropic-version: 2026-10-21' \
    -H 'anthropic-beta: managed-agents-2026-04-01' \
    --aws-sigv4 "aws:amz:$AWS_REGION:aws-external-anthropic" \
    --user "$AWS_ACCESS_KEY_ID:$AWS_SECRET_ACCESS_KEY" \
    -H "x-amz-security-token: $AWS_SESSION_TOKEN" \
    -H "anthropic-workspace-id: $ANTHROPIC_AWS_WORKSPACE_ID"
```

#### Example (Google Cloud, Anthropic managed)

```bash
curl https://claude.googleapis.com/v1/projects/$ANTHROPIC_GOOGLE_CLOUD_PROJECT/locations/global/workspaces/$ANTHROPIC_GOOGLE_CLOUD_WORKSPACE_ID/invoke/v1/environments/$ENVIRONMENT_ID/work/$WORK_ID \
    -H 'anthropic-version: 2026-10-21' \
    -H 'anthropic-beta: managed-agents-2026-04-01' \
    -H "Authorization: Bearer $(gcloud auth application-default print-access-token)"
```

### Poll for Work

**GET** `/v1/environments/{environment_id}/work/poll`

Note: these endpoints are called automatically by the pre-built environment worker provided in the SDKs and CLI, for orchestrating sessions with self-hosted sandbox environments. They are included here as a reference; you do not need to invoke them directly.

Long poll for work items in the queue.

#### Path parameters

- `environment_id: string`

#### Query parameters

- `block_ms: optional number`

  How long to wait for work to arrive before returning. Must be 1-999 in milliseconds. Defaults to non-blocking (returns immediately if no work is available).

  minimum: 1

- `reclaim_older_than_ms: optional number`

  Reclaim unacknowledged work items older than this many milliseconds. If omitted, uses the default (5000ms).

  minimum: 1

#### Headers

- `"anthropic-version": optional string`

  The version of the Claude API you want to use.

  Read more about versioning and our version history [here](https://platform.claude.com/docs/en/api/versioning?sdk=http).

- `"anthropic-beta": optional array of AnthropicBeta`

  Optional header to specify the beta version(s) you want to use.

  - `string`

  - `"computer-use-2024-10-22"`

  - `"computer-use-2025-01-24"`

  - `"output-128k-2025-02-19"`

  - `"mcp-client-2025-04-04"`

  - `"mcp-client-2025-11-20"`

  - `"dev-full-thinking-2025-05-14"`

  - `"interleaved-thinking-2025-05-14"`

  - `"code-execution-2025-05-22"`

  - `"context-1m-2025-08-07"`

  - `"context-management-2025-06-27"`

  - `"model-context-window-exceeded-2025-08-26"`

  - `"fast-mode-2026-02-01"`

  - `"output-300k-2026-03-24"`

  - `"user-profiles-2026-03-24"`

  - `"user-profiles-2026-08-18"`

  - `"user-profiles-2026-09-04"`

  - `"advisor-tool-2026-03-01"`

  - `"managed-agents-2026-04-01"`

  - `"dreaming-2026-04-21"`

  - `"thinking-token-count-2026-05-13"`

  - `"server-side-fallback-2026-06-01"`

  - `"server-side-fallback-2026-07-01"`

  - `"fallback-credit-2026-06-01"`

  - `"fallback-credit-2026-07-01"`

  - `"agent-memory-2026-07-22"`

  - `"mid-conversation-tool-changes-2026-07-01"`

  - `"compact-2026-01-12"`

  - `"computer-use-2025-11-24"`

  - `"mcp-tunnels-2026-06-22"`

  - `"structured-outputs-2025-11-13"`

  - `"task-budgets-2026-03-13"`

  - `"thinking-display-updates-2026-08-18"`

  - `"mid-conversation-output-config-2026-07-01"`

  - `"thinking-binding-controls-2026-08-01"`

  - `"mid-conversation-system-clear-at-2026-08-21"`

  - `"compact-2026-09-04"`

  - `"inline-tools-2026-09-15"`

  - `"mcp-client-2026-09-15"`

  - `"ce-plugins-2026-09-01"`

  - `"spend-limit-reads-2026-09-26"`

  - `"telemetry-destinations-2026-08-11"`

  - `"webhooks-2026-10-07"`

  - `"admin-user-sign-out-2026-10-08"`

  - `"message-threads-2026-08-12"`

  - `"analytics-usage-cost-2026-08-24"`

  - `"experimental-claude-tag-2026-10-21"`

  - `"admin-ip-allowlist-2026-10-22"`

  - `"ce-claude-code-managed-settings-2026-10-06"`

  - `"ce-connectors-2026-09-16"`

  - `"ce-project-tags-2026-10-09"`

  - `"efs-2026-10-01"`

  - `"google-managed-data-controls-2026-09-01"`

  - `"mcp-client-2026-11-21"`

  - `"platform-efs-attestation-2026-11-05"`

  - `"resumption-2026-10-08"`

  - `"thinking-display-titles-2026-12-01"`

  - `"user-profiles-billing-2026-10-01"`

- `"Anthropic-Worker-ID": optional string`

  Unique identifier for the specific worker polling, used to track aggregated environment-level work metrics in Console

#### Returns

- `BetaSelfHostedWork object`

  Work resource representing a unit of work in a self-hosted environment.

  Work items are queued when sessions are created or when long-dormant sessions
  receive new messages. The environment worker polls for work to execute in a
  self-hosted sandbox.

  - `type: "work"`

    The type of object (always 'work')

    default: work

  - `id: string`

    Work identifier (e.g., 'work_...')

  - `acknowledged_at: string or null`

    RFC 3339 timestamp when the work item was acknowledged and assigned to a self-hosted sandbox

  - `created_at: string`

    RFC 3339 timestamp when work was created

  - `data: BetaSessionWorkData`

    The actual work to be performed

    - `type: "session"`

      Type of work data

    - `id: string`

      Session identifier (e.g., 'session_...')

  - `environment_id: string`

    Environment identifier this work belongs to (e.g., `env_...`)

  - `latest_heartbeat_at: string or null`

    RFC 3339 timestamp of the most recent heartbeat

  - `metadata: map[string]`

    User-provided metadata key-value pairs associated with this work item

  - `secret: string or null`

    Credential payload used by the environment worker to execute this work item. May be populated when polling for work; null on all other retrieval paths.

  - `started_at: string or null`

    RFC 3339 timestamp when work execution started

  - `state: "queued" or "starting" or "active" or 2 more`

    Current state of the work item

    - `"queued"`

    - `"starting"`

    - `"active"`

    - `"stopping"`

    - `"stopped"`

  - `stop_requested_at: string or null`

    RFC 3339 timestamp when stop was requested

  - `stopped_at: string or null`

    RFC 3339 timestamp when work execution stopped

#### Example

```bash
curl https://api.anthropic.com/v1/environments/$ENVIRONMENT_ID/work/poll \
    -H 'anthropic-version: 2026-10-21' \
    -H 'anthropic-beta: managed-agents-2026-04-01' \
    -H "Authorization: Bearer $ANTHROPIC_API_KEY"
```

##### Response (200)

```json
{
  "id": "id",
  "acknowledged_at": "acknowledged_at",
  "created_at": "created_at",
  "data": {
    "id": "id",
    "type": "session"
  },
  "environment_id": "environment_id",
  "latest_heartbeat_at": "latest_heartbeat_at",
  "metadata": {
    "foo": "string"
  },
  "secret": "secret",
  "started_at": "started_at",
  "state": "queued",
  "stop_requested_at": "stop_requested_at",
  "stopped_at": "stopped_at",
  "type": "work"
}
```

#### Example (Claude Platform on AWS)

```bash
curl https://aws-external-anthropic.$AWS_REGION.api.aws/v1/environments/$ENVIRONMENT_ID/work/poll \
    -H 'anthropic-version: 2026-10-21' \
    -H 'anthropic-beta: managed-agents-2026-04-01' \
    --aws-sigv4 "aws:amz:$AWS_REGION:aws-external-anthropic" \
    --user "$AWS_ACCESS_KEY_ID:$AWS_SECRET_ACCESS_KEY" \
    -H "x-amz-security-token: $AWS_SESSION_TOKEN" \
    -H "anthropic-workspace-id: $ANTHROPIC_AWS_WORKSPACE_ID"
```

#### Example (Google Cloud, Anthropic managed)

```bash
curl https://claude.googleapis.com/v1/projects/$ANTHROPIC_GOOGLE_CLOUD_PROJECT/locations/global/workspaces/$ANTHROPIC_GOOGLE_CLOUD_WORKSPACE_ID/invoke/v1/environments/$ENVIRONMENT_ID/work/poll \
    -H 'anthropic-version: 2026-10-21' \
    -H 'anthropic-beta: managed-agents-2026-04-01' \
    -H "Authorization: Bearer $(gcloud auth application-default print-access-token)"
```

### Acknowledge Work

**POST** `/v1/environments/{environment_id}/work/{work_id}/ack`

Note: these endpoints are called automatically by the pre-built environment worker provided in the SDKs and CLI, for orchestrating sessions with self-hosted sandbox environments. They are included here as a reference; you do not need to invoke them directly.

Acknowledge receipt of a work item, transitioning it from 'queued' to 'starting' and removing it from the queue.

#### Path parameters

- `environment_id: string`

- `work_id: string`

#### Headers

- `"anthropic-version": optional string`

  The version of the Claude API you want to use.

  Read more about versioning and our version history [here](https://platform.claude.com/docs/en/api/versioning?sdk=http).

- `"anthropic-beta": optional array of AnthropicBeta`

  Optional header to specify the beta version(s) you want to use.

  - `string`

  - `"computer-use-2024-10-22"`

  - `"computer-use-2025-01-24"`

  - `"output-128k-2025-02-19"`

  - `"mcp-client-2025-04-04"`

  - `"mcp-client-2025-11-20"`

  - `"dev-full-thinking-2025-05-14"`

  - `"interleaved-thinking-2025-05-14"`

  - `"code-execution-2025-05-22"`

  - `"context-1m-2025-08-07"`

  - `"context-management-2025-06-27"`

  - `"model-context-window-exceeded-2025-08-26"`

  - `"fast-mode-2026-02-01"`

  - `"output-300k-2026-03-24"`

  - `"user-profiles-2026-03-24"`

  - `"user-profiles-2026-08-18"`

  - `"user-profiles-2026-09-04"`

  - `"advisor-tool-2026-03-01"`

  - `"managed-agents-2026-04-01"`

  - `"dreaming-2026-04-21"`

  - `"thinking-token-count-2026-05-13"`

  - `"server-side-fallback-2026-06-01"`

  - `"server-side-fallback-2026-07-01"`

  - `"fallback-credit-2026-06-01"`

  - `"fallback-credit-2026-07-01"`

  - `"agent-memory-2026-07-22"`

  - `"mid-conversation-tool-changes-2026-07-01"`

  - `"compact-2026-01-12"`

  - `"computer-use-2025-11-24"`

  - `"mcp-tunnels-2026-06-22"`

  - `"structured-outputs-2025-11-13"`

  - `"task-budgets-2026-03-13"`

  - `"thinking-display-updates-2026-08-18"`

  - `"mid-conversation-output-config-2026-07-01"`

  - `"thinking-binding-controls-2026-08-01"`

  - `"mid-conversation-system-clear-at-2026-08-21"`

  - `"compact-2026-09-04"`

  - `"inline-tools-2026-09-15"`

  - `"mcp-client-2026-09-15"`

  - `"ce-plugins-2026-09-01"`

  - `"spend-limit-reads-2026-09-26"`

  - `"telemetry-destinations-2026-08-11"`

  - `"webhooks-2026-10-07"`

  - `"admin-user-sign-out-2026-10-08"`

  - `"message-threads-2026-08-12"`

  - `"analytics-usage-cost-2026-08-24"`

  - `"experimental-claude-tag-2026-10-21"`

  - `"admin-ip-allowlist-2026-10-22"`

  - `"ce-claude-code-managed-settings-2026-10-06"`

  - `"ce-connectors-2026-09-16"`

  - `"ce-project-tags-2026-10-09"`

  - `"efs-2026-10-01"`

  - `"google-managed-data-controls-2026-09-01"`

  - `"mcp-client-2026-11-21"`

  - `"platform-efs-attestation-2026-11-05"`

  - `"resumption-2026-10-08"`

  - `"thinking-display-titles-2026-12-01"`

  - `"user-profiles-billing-2026-10-01"`

#### Returns

- `BetaSelfHostedWork object`

  Work resource representing a unit of work in a self-hosted environment.

  Work items are queued when sessions are created or when long-dormant sessions
  receive new messages. The environment worker polls for work to execute in a
  self-hosted sandbox.

  - `type: "work"`

    The type of object (always 'work')

    default: work

  - `id: string`

    Work identifier (e.g., 'work_...')

  - `acknowledged_at: string or null`

    RFC 3339 timestamp when the work item was acknowledged and assigned to a self-hosted sandbox

  - `created_at: string`

    RFC 3339 timestamp when work was created

  - `data: BetaSessionWorkData`

    The actual work to be performed

    - `type: "session"`

      Type of work data

    - `id: string`

      Session identifier (e.g., 'session_...')

  - `environment_id: string`

    Environment identifier this work belongs to (e.g., `env_...`)

  - `latest_heartbeat_at: string or null`

    RFC 3339 timestamp of the most recent heartbeat

  - `metadata: map[string]`

    User-provided metadata key-value pairs associated with this work item

  - `secret: string or null`

    Credential payload used by the environment worker to execute this work item. May be populated when polling for work; null on all other retrieval paths.

  - `started_at: string or null`

    RFC 3339 timestamp when work execution started

  - `state: "queued" or "starting" or "active" or 2 more`

    Current state of the work item

    - `"queued"`

    - `"starting"`

    - `"active"`

    - `"stopping"`

    - `"stopped"`

  - `stop_requested_at: string or null`

    RFC 3339 timestamp when stop was requested

  - `stopped_at: string or null`

    RFC 3339 timestamp when work execution stopped

#### Example

```bash
curl https://api.anthropic.com/v1/environments/$ENVIRONMENT_ID/work/$WORK_ID/ack \
    -X POST \
    -H 'Content-Length: 0' \
    -H 'anthropic-version: 2026-10-21' \
    -H 'anthropic-beta: managed-agents-2026-04-01' \
    -H "Authorization: Bearer $ANTHROPIC_API_KEY"
```

##### Response (200)

```json
{
  "id": "id",
  "acknowledged_at": "acknowledged_at",
  "created_at": "created_at",
  "data": {
    "id": "id",
    "type": "session"
  },
  "environment_id": "environment_id",
  "latest_heartbeat_at": "latest_heartbeat_at",
  "metadata": {
    "foo": "string"
  },
  "secret": "secret",
  "started_at": "started_at",
  "state": "queued",
  "stop_requested_at": "stop_requested_at",
  "stopped_at": "stopped_at",
  "type": "work"
}
```

#### Example (Claude Platform on AWS)

```bash
curl https://aws-external-anthropic.$AWS_REGION.api.aws/v1/environments/$ENVIRONMENT_ID/work/$WORK_ID/ack \
    -X POST \
    -H 'anthropic-version: 2026-10-21' \
    -H 'anthropic-beta: managed-agents-2026-04-01' \
    --aws-sigv4 "aws:amz:$AWS_REGION:aws-external-anthropic" \
    --user "$AWS_ACCESS_KEY_ID:$AWS_SECRET_ACCESS_KEY" \
    -H "x-amz-security-token: $AWS_SESSION_TOKEN" \
    -H "anthropic-workspace-id: $ANTHROPIC_AWS_WORKSPACE_ID"
```

#### Example (Google Cloud, Anthropic managed)

```bash
curl https://claude.googleapis.com/v1/projects/$ANTHROPIC_GOOGLE_CLOUD_PROJECT/locations/global/workspaces/$ANTHROPIC_GOOGLE_CLOUD_WORKSPACE_ID/invoke/v1/environments/$ENVIRONMENT_ID/work/$WORK_ID/ack \
    -X POST \
    -H 'Content-Length: 0' \
    -H 'anthropic-version: 2026-10-21' \
    -H 'anthropic-beta: managed-agents-2026-04-01' \
    -H "Authorization: Bearer $(gcloud auth application-default print-access-token)"
```

### Record Heartbeat

**POST** `/v1/environments/{environment_id}/work/{work_id}/heartbeat`

Note: these endpoints are called automatically by the pre-built environment worker provided in the SDKs and CLI, for orchestrating sessions with self-hosted sandbox environments. They are included here as a reference; you do not need to invoke them directly.

Record a heartbeat for a work item to maintain the lease.

#### Path parameters

- `environment_id: string`

- `work_id: string`

#### Query parameters

- `desired_ttl_seconds: optional number`

  Desired TTL in seconds

- `expected_last_heartbeat: optional string`

  Expected last_heartbeat for conditional update (optimistic concurrency). Use literal 'NO_HEARTBEAT' to claim an unclaimed lease (first heartbeat). For subsequent heartbeats, echo the server's previous last_heartbeat value exactly. Returns 412 Precondition Failed if the actual value doesn't match. The server does not compare the value when the work item is 'stopping' or 'stopped'.

#### Headers

- `"anthropic-version": optional string`

  The version of the Claude API you want to use.

  Read more about versioning and our version history [here](https://platform.claude.com/docs/en/api/versioning?sdk=http).

- `"anthropic-beta": optional array of AnthropicBeta`

  Optional header to specify the beta version(s) you want to use.

  - `string`

  - `"computer-use-2024-10-22"`

  - `"computer-use-2025-01-24"`

  - `"output-128k-2025-02-19"`

  - `"mcp-client-2025-04-04"`

  - `"mcp-client-2025-11-20"`

  - `"dev-full-thinking-2025-05-14"`

  - `"interleaved-thinking-2025-05-14"`

  - `"code-execution-2025-05-22"`

  - `"context-1m-2025-08-07"`

  - `"context-management-2025-06-27"`

  - `"model-context-window-exceeded-2025-08-26"`

  - `"fast-mode-2026-02-01"`

  - `"output-300k-2026-03-24"`

  - `"user-profiles-2026-03-24"`

  - `"user-profiles-2026-08-18"`

  - `"user-profiles-2026-09-04"`

  - `"advisor-tool-2026-03-01"`

  - `"managed-agents-2026-04-01"`

  - `"dreaming-2026-04-21"`

  - `"thinking-token-count-2026-05-13"`

  - `"server-side-fallback-2026-06-01"`

  - `"server-side-fallback-2026-07-01"`

  - `"fallback-credit-2026-06-01"`

  - `"fallback-credit-2026-07-01"`

  - `"agent-memory-2026-07-22"`

  - `"mid-conversation-tool-changes-2026-07-01"`

  - `"compact-2026-01-12"`

  - `"computer-use-2025-11-24"`

  - `"mcp-tunnels-2026-06-22"`

  - `"structured-outputs-2025-11-13"`

  - `"task-budgets-2026-03-13"`

  - `"thinking-display-updates-2026-08-18"`

  - `"mid-conversation-output-config-2026-07-01"`

  - `"thinking-binding-controls-2026-08-01"`

  - `"mid-conversation-system-clear-at-2026-08-21"`

  - `"compact-2026-09-04"`

  - `"inline-tools-2026-09-15"`

  - `"mcp-client-2026-09-15"`

  - `"ce-plugins-2026-09-01"`

  - `"spend-limit-reads-2026-09-26"`

  - `"telemetry-destinations-2026-08-11"`

  - `"webhooks-2026-10-07"`

  - `"admin-user-sign-out-2026-10-08"`

  - `"message-threads-2026-08-12"`

  - `"analytics-usage-cost-2026-08-24"`

  - `"experimental-claude-tag-2026-10-21"`

  - `"admin-ip-allowlist-2026-10-22"`

  - `"ce-claude-code-managed-settings-2026-10-06"`

  - `"ce-connectors-2026-09-16"`

  - `"ce-project-tags-2026-10-09"`

  - `"efs-2026-10-01"`

  - `"google-managed-data-controls-2026-09-01"`

  - `"mcp-client-2026-11-21"`

  - `"platform-efs-attestation-2026-11-05"`

  - `"resumption-2026-10-08"`

  - `"thinking-display-titles-2026-12-01"`

  - `"user-profiles-billing-2026-10-01"`

#### Returns

- `BetaSelfHostedWorkHeartbeatResponse object`

  Response after recording a heartbeat for a work item.

  - `type: "work_heartbeat"`

    The type of response

    default: work_heartbeat

  - `last_heartbeat: string`

    RFC 3339 timestamp of the most recent heartbeat recorded for this work item, or an empty string if none has been recorded

  - `lease_extended: boolean`

    Whether the heartbeat succeeded in extending the lease

  - `state: "queued" or "starting" or "active" or 2 more`

    Current state of the work item (active/stopping/stopped)

    - `"queued"`

    - `"starting"`

    - `"active"`

    - `"stopping"`

    - `"stopped"`

  - `ttl_seconds: number`

    Effective TTL applied to the lease

#### Errors

Any method can also return the general [HTTP errors](https://platform.claude.com/docs/en/api/errors?sdk=http).

Each code below is the value of `error.details.error_code` in the response body.

- `heartbeat_precondition_failed` (HTTP status 412)

  `expected_last_heartbeat` does not match the stored heartbeat, so another worker may hold the lease.

#### Example

```bash
curl https://api.anthropic.com/v1/environments/$ENVIRONMENT_ID/work/$WORK_ID/heartbeat \
    -X POST \
    -H 'Content-Length: 0' \
    -H 'anthropic-version: 2026-10-21' \
    -H 'anthropic-beta: managed-agents-2026-04-01' \
    -H "Authorization: Bearer $ANTHROPIC_API_KEY"
```

##### Response (200)

```json
{
  "last_heartbeat": "last_heartbeat",
  "lease_extended": true,
  "state": "queued",
  "ttl_seconds": 0,
  "type": "work_heartbeat"
}
```

#### Example (Claude Platform on AWS)

```bash
curl https://aws-external-anthropic.$AWS_REGION.api.aws/v1/environments/$ENVIRONMENT_ID/work/$WORK_ID/heartbeat \
    -X POST \
    -H 'anthropic-version: 2026-10-21' \
    -H 'anthropic-beta: managed-agents-2026-04-01' \
    --aws-sigv4 "aws:amz:$AWS_REGION:aws-external-anthropic" \
    --user "$AWS_ACCESS_KEY_ID:$AWS_SECRET_ACCESS_KEY" \
    -H "x-amz-security-token: $AWS_SESSION_TOKEN" \
    -H "anthropic-workspace-id: $ANTHROPIC_AWS_WORKSPACE_ID"
```

#### Example (Google Cloud, Anthropic managed)

```bash
curl https://claude.googleapis.com/v1/projects/$ANTHROPIC_GOOGLE_CLOUD_PROJECT/locations/global/workspaces/$ANTHROPIC_GOOGLE_CLOUD_WORKSPACE_ID/invoke/v1/environments/$ENVIRONMENT_ID/work/$WORK_ID/heartbeat \
    -X POST \
    -H 'Content-Length: 0' \
    -H 'anthropic-version: 2026-10-21' \
    -H 'anthropic-beta: managed-agents-2026-04-01' \
    -H "Authorization: Bearer $(gcloud auth application-default print-access-token)"
```

### Stop Work

**POST** `/v1/environments/{environment_id}/work/{work_id}/stop`

Stop a work item, initiating graceful or forced shutdown.

#### Path parameters

- `environment_id: string`

- `work_id: string`

#### Headers

- `"anthropic-version": optional string`

  The version of the Claude API you want to use.

  Read more about versioning and our version history [here](https://platform.claude.com/docs/en/api/versioning?sdk=http).

- `"anthropic-beta": optional array of AnthropicBeta`

  Optional header to specify the beta version(s) you want to use.

  - `string`

  - `"computer-use-2024-10-22"`

  - `"computer-use-2025-01-24"`

  - `"output-128k-2025-02-19"`

  - `"mcp-client-2025-04-04"`

  - `"mcp-client-2025-11-20"`

  - `"dev-full-thinking-2025-05-14"`

  - `"interleaved-thinking-2025-05-14"`

  - `"code-execution-2025-05-22"`

  - `"context-1m-2025-08-07"`

  - `"context-management-2025-06-27"`

  - `"model-context-window-exceeded-2025-08-26"`

  - `"fast-mode-2026-02-01"`

  - `"output-300k-2026-03-24"`

  - `"user-profiles-2026-03-24"`

  - `"user-profiles-2026-08-18"`

  - `"user-profiles-2026-09-04"`

  - `"advisor-tool-2026-03-01"`

  - `"managed-agents-2026-04-01"`

  - `"dreaming-2026-04-21"`

  - `"thinking-token-count-2026-05-13"`

  - `"server-side-fallback-2026-06-01"`

  - `"server-side-fallback-2026-07-01"`

  - `"fallback-credit-2026-06-01"`

  - `"fallback-credit-2026-07-01"`

  - `"agent-memory-2026-07-22"`

  - `"mid-conversation-tool-changes-2026-07-01"`

  - `"compact-2026-01-12"`

  - `"computer-use-2025-11-24"`

  - `"mcp-tunnels-2026-06-22"`

  - `"structured-outputs-2025-11-13"`

  - `"task-budgets-2026-03-13"`

  - `"thinking-display-updates-2026-08-18"`

  - `"mid-conversation-output-config-2026-07-01"`

  - `"thinking-binding-controls-2026-08-01"`

  - `"mid-conversation-system-clear-at-2026-08-21"`

  - `"compact-2026-09-04"`

  - `"inline-tools-2026-09-15"`

  - `"mcp-client-2026-09-15"`

  - `"ce-plugins-2026-09-01"`

  - `"spend-limit-reads-2026-09-26"`

  - `"telemetry-destinations-2026-08-11"`

  - `"webhooks-2026-10-07"`

  - `"admin-user-sign-out-2026-10-08"`

  - `"message-threads-2026-08-12"`

  - `"analytics-usage-cost-2026-08-24"`

  - `"experimental-claude-tag-2026-10-21"`

  - `"admin-ip-allowlist-2026-10-22"`

  - `"ce-claude-code-managed-settings-2026-10-06"`

  - `"ce-connectors-2026-09-16"`

  - `"ce-project-tags-2026-10-09"`

  - `"efs-2026-10-01"`

  - `"google-managed-data-controls-2026-09-01"`

  - `"mcp-client-2026-11-21"`

  - `"platform-efs-attestation-2026-11-05"`

  - `"resumption-2026-10-08"`

  - `"thinking-display-titles-2026-12-01"`

  - `"user-profiles-billing-2026-10-01"`

- `"anthropic-workspace-id": optional string`

  Optional header to select the Workspace for this request. The value is a Workspace ID (for example, `wrkspc_011CZkZaBF1tNoB5wlCeusgy`).

  Only needed for credentials that can act on more than one Workspace. A credential that belongs to a specific Workspace may omit it; if sent, it must match that Workspace.

#### Body parameters

- `force: optional boolean`

  If true, immediately stop work without graceful shutdown

  default: false

#### Returns

- `BetaSelfHostedWork object`

  Work resource representing a unit of work in a self-hosted environment.

  Work items are queued when sessions are created or when long-dormant sessions
  receive new messages. The environment worker polls for work to execute in a
  self-hosted sandbox.

  - `type: "work"`

    The type of object (always 'work')

    default: work

  - `id: string`

    Work identifier (e.g., 'work_...')

  - `acknowledged_at: string or null`

    RFC 3339 timestamp when the work item was acknowledged and assigned to a self-hosted sandbox

  - `created_at: string`

    RFC 3339 timestamp when work was created

  - `data: BetaSessionWorkData`

    The actual work to be performed

    - `type: "session"`

      Type of work data

    - `id: string`

      Session identifier (e.g., 'session_...')

  - `environment_id: string`

    Environment identifier this work belongs to (e.g., `env_...`)

  - `latest_heartbeat_at: string or null`

    RFC 3339 timestamp of the most recent heartbeat

  - `metadata: map[string]`

    User-provided metadata key-value pairs associated with this work item

  - `secret: string or null`

    Credential payload used by the environment worker to execute this work item. May be populated when polling for work; null on all other retrieval paths.

  - `started_at: string or null`

    RFC 3339 timestamp when work execution started

  - `state: "queued" or "starting" or "active" or 2 more`

    Current state of the work item

    - `"queued"`

    - `"starting"`

    - `"active"`

    - `"stopping"`

    - `"stopped"`

  - `stop_requested_at: string or null`

    RFC 3339 timestamp when stop was requested

  - `stopped_at: string or null`

    RFC 3339 timestamp when work execution stopped

#### Errors

Any method can also return the general [HTTP errors](https://platform.claude.com/docs/en/api/errors?sdk=http).

Each code below is the value of `error.details.error_code` in the response body.

- `claude_code_key_creator_not_member` (HTTP status 400)

  The API key belongs to the Claude Code workspace, and the user who created it is no longer a member of the organization or of that workspace.

- `organization_on_hold` (HTTP status 400)

  Anthropic has disabled the organization for trust and safety reasons. An organization disabled for any other reason, such as billing, does not get this code. `appeal_url`, when present, is where the organization can appeal.

#### Example

```bash
curl https://api.anthropic.com/v1/environments/$ENVIRONMENT_ID/work/$WORK_ID/stop \
    -H 'Content-Type: application/json' \
    -H 'anthropic-version: 2026-10-21' \
    -H 'anthropic-beta: managed-agents-2026-04-01' \
    -H "Authorization: Bearer $ANTHROPIC_API_KEY" \
    -d '{}'
```

##### Response (200)

```json
{
  "id": "id",
  "acknowledged_at": "acknowledged_at",
  "created_at": "created_at",
  "data": {
    "id": "id",
    "type": "session"
  },
  "environment_id": "environment_id",
  "latest_heartbeat_at": "latest_heartbeat_at",
  "metadata": {
    "foo": "string"
  },
  "secret": "secret",
  "started_at": "started_at",
  "state": "queued",
  "stop_requested_at": "stop_requested_at",
  "stopped_at": "stopped_at",
  "type": "work"
}
```

#### Example (Claude Platform on AWS)

```bash
curl https://aws-external-anthropic.$AWS_REGION.api.aws/v1/environments/$ENVIRONMENT_ID/work/$WORK_ID/stop \
    -H 'Content-Type: application/json' \
    -H 'anthropic-version: 2026-10-21' \
    -H 'anthropic-beta: managed-agents-2026-04-01' \
    --aws-sigv4 "aws:amz:$AWS_REGION:aws-external-anthropic" \
    --user "$AWS_ACCESS_KEY_ID:$AWS_SECRET_ACCESS_KEY" \
    -H "x-amz-security-token: $AWS_SESSION_TOKEN" \
    -H "anthropic-workspace-id: $ANTHROPIC_AWS_WORKSPACE_ID" \
    -d '{}'
```

#### Example (Google Cloud, Anthropic managed)

```bash
curl https://claude.googleapis.com/v1/projects/$ANTHROPIC_GOOGLE_CLOUD_PROJECT/locations/global/workspaces/$ANTHROPIC_GOOGLE_CLOUD_WORKSPACE_ID/invoke/v1/environments/$ENVIRONMENT_ID/work/$WORK_ID/stop \
    -H 'Content-Type: application/json' \
    -H 'anthropic-version: 2026-10-21' \
    -H 'anthropic-beta: managed-agents-2026-04-01' \
    -H "Authorization: Bearer $(gcloud auth application-default print-access-token)" \
    -d '{}'
```

### List Work Items

**GET** `/v1/environments/{environment_id}/work`

List work items in an environment.

This endpoint accepts the environment key as a bearer token. It rejects a Claude API key. On [Claude Platform on AWS](https://platform.claude.com/docs/en/build-with-claude/claude-platform-on-aws?sdk=http) or [Claude Models on Google Cloud (Anthropic managed)](https://platform.claude.com/docs/en/build-with-claude/claude-models-on-google-cloud/anthropic-managed?sdk=http), use that platform's credentials instead.

#### Path parameters

- `environment_id: string`

#### Query parameters

- `limit: optional number`

  Maximum number of work items to return

  default: 20, minimum: 1, maximum: 1000

- `page: optional string`

  Opaque cursor from previous response for pagination

#### Headers

- `"anthropic-version": optional string`

  The version of the Claude API you want to use.

  Read more about versioning and our version history [here](https://platform.claude.com/docs/en/api/versioning?sdk=http).

- `"anthropic-beta": optional array of AnthropicBeta`

  Optional header to specify the beta version(s) you want to use.

  - `string`

  - `"computer-use-2024-10-22"`

  - `"computer-use-2025-01-24"`

  - `"output-128k-2025-02-19"`

  - `"mcp-client-2025-04-04"`

  - `"mcp-client-2025-11-20"`

  - `"dev-full-thinking-2025-05-14"`

  - `"interleaved-thinking-2025-05-14"`

  - `"code-execution-2025-05-22"`

  - `"context-1m-2025-08-07"`

  - `"context-management-2025-06-27"`

  - `"model-context-window-exceeded-2025-08-26"`

  - `"fast-mode-2026-02-01"`

  - `"output-300k-2026-03-24"`

  - `"user-profiles-2026-03-24"`

  - `"user-profiles-2026-08-18"`

  - `"user-profiles-2026-09-04"`

  - `"advisor-tool-2026-03-01"`

  - `"managed-agents-2026-04-01"`

  - `"dreaming-2026-04-21"`

  - `"thinking-token-count-2026-05-13"`

  - `"server-side-fallback-2026-06-01"`

  - `"server-side-fallback-2026-07-01"`

  - `"fallback-credit-2026-06-01"`

  - `"fallback-credit-2026-07-01"`

  - `"agent-memory-2026-07-22"`

  - `"mid-conversation-tool-changes-2026-07-01"`

  - `"compact-2026-01-12"`

  - `"computer-use-2025-11-24"`

  - `"mcp-tunnels-2026-06-22"`

  - `"structured-outputs-2025-11-13"`

  - `"task-budgets-2026-03-13"`

  - `"thinking-display-updates-2026-08-18"`

  - `"mid-conversation-output-config-2026-07-01"`

  - `"thinking-binding-controls-2026-08-01"`

  - `"mid-conversation-system-clear-at-2026-08-21"`

  - `"compact-2026-09-04"`

  - `"inline-tools-2026-09-15"`

  - `"mcp-client-2026-09-15"`

  - `"ce-plugins-2026-09-01"`

  - `"spend-limit-reads-2026-09-26"`

  - `"telemetry-destinations-2026-08-11"`

  - `"webhooks-2026-10-07"`

  - `"admin-user-sign-out-2026-10-08"`

  - `"message-threads-2026-08-12"`

  - `"analytics-usage-cost-2026-08-24"`

  - `"experimental-claude-tag-2026-10-21"`

  - `"admin-ip-allowlist-2026-10-22"`

  - `"ce-claude-code-managed-settings-2026-10-06"`

  - `"ce-connectors-2026-09-16"`

  - `"ce-project-tags-2026-10-09"`

  - `"efs-2026-10-01"`

  - `"google-managed-data-controls-2026-09-01"`

  - `"mcp-client-2026-11-21"`

  - `"platform-efs-attestation-2026-11-05"`

  - `"resumption-2026-10-08"`

  - `"thinking-display-titles-2026-12-01"`

  - `"user-profiles-billing-2026-10-01"`

#### Returns

- `BetaSelfHostedWorkListResponse object`

  Response when listing work items with cursor-based pagination.

  - `data: array of BetaSelfHostedWork`

    List of work items

    - `type: "work"`

      The type of object (always 'work')

      default: work

    - `id: string`

      Work identifier (e.g., 'work_...')

    - `acknowledged_at: string or null`

      RFC 3339 timestamp when the work item was acknowledged and assigned to a self-hosted sandbox

    - `created_at: string`

      RFC 3339 timestamp when work was created

    - `data: BetaSessionWorkData`

      The actual work to be performed

      - `type: "session"`

        Type of work data

      - `id: string`

        Session identifier (e.g., 'session_...')

    - `environment_id: string`

      Environment identifier this work belongs to (e.g., `env_...`)

    - `latest_heartbeat_at: string or null`

      RFC 3339 timestamp of the most recent heartbeat

    - `metadata: map[string]`

      User-provided metadata key-value pairs associated with this work item

    - `secret: string or null`

      Credential payload used by the environment worker to execute this work item. May be populated when polling for work; null on all other retrieval paths.

    - `started_at: string or null`

      RFC 3339 timestamp when work execution started

    - `state: "queued" or "starting" or "active" or 2 more`

      Current state of the work item

      - `"queued"`

      - `"starting"`

      - `"active"`

      - `"stopping"`

      - `"stopped"`

    - `stop_requested_at: string or null`

      RFC 3339 timestamp when stop was requested

    - `stopped_at: string or null`

      RFC 3339 timestamp when work execution stopped

  - `next_page: string or null`

    Opaque cursor for fetching the next page of results

#### Example

```bash
curl https://api.anthropic.com/v1/environments/$ENVIRONMENT_ID/work \
    -H 'anthropic-version: 2026-10-21' \
    -H 'anthropic-beta: managed-agents-2026-04-01' \
    -H "Authorization: Bearer $ANTHROPIC_API_KEY"
```

##### Response (200)

```json
{
  "data": [
    {
      "id": "id",
      "acknowledged_at": "acknowledged_at",
      "created_at": "created_at",
      "data": {
        "id": "id",
        "type": "session"
      },
      "environment_id": "environment_id",
      "latest_heartbeat_at": "latest_heartbeat_at",
      "metadata": {
        "foo": "string"
      },
      "secret": "secret",
      "started_at": "started_at",
      "state": "queued",
      "stop_requested_at": "stop_requested_at",
      "stopped_at": "stopped_at",
      "type": "work"
    }
  ],
  "next_page": "next_page"
}
```

#### Example (Claude Platform on AWS)

```bash
curl https://aws-external-anthropic.$AWS_REGION.api.aws/v1/environments/$ENVIRONMENT_ID/work \
    -H 'anthropic-version: 2026-10-21' \
    -H 'anthropic-beta: managed-agents-2026-04-01' \
    --aws-sigv4 "aws:amz:$AWS_REGION:aws-external-anthropic" \
    --user "$AWS_ACCESS_KEY_ID:$AWS_SECRET_ACCESS_KEY" \
    -H "x-amz-security-token: $AWS_SESSION_TOKEN" \
    -H "anthropic-workspace-id: $ANTHROPIC_AWS_WORKSPACE_ID"
```

#### Example (Google Cloud, Anthropic managed)

```bash
curl https://claude.googleapis.com/v1/projects/$ANTHROPIC_GOOGLE_CLOUD_PROJECT/locations/global/workspaces/$ANTHROPIC_GOOGLE_CLOUD_WORKSPACE_ID/invoke/v1/environments/$ENVIRONMENT_ID/work \
    -H 'anthropic-version: 2026-10-21' \
    -H 'anthropic-beta: managed-agents-2026-04-01' \
    -H "Authorization: Bearer $(gcloud auth application-default print-access-token)"
```

### Update Work Item

**POST** `/v1/environments/{environment_id}/work/{work_id}`

Update work item metadata with merge semantics.

This endpoint accepts a Claude API key. It rejects the environment key and the work item's `secret`. On [Claude Platform on AWS](https://platform.claude.com/docs/en/build-with-claude/claude-platform-on-aws?sdk=http) or [Claude Models on Google Cloud (Anthropic managed)](https://platform.claude.com/docs/en/build-with-claude/claude-models-on-google-cloud/anthropic-managed?sdk=http), use that platform's credentials instead.

#### Path parameters

- `environment_id: string`

- `work_id: string`

#### Headers

- `"anthropic-version": optional string`

  The version of the Claude API you want to use.

  Read more about versioning and our version history [here](https://platform.claude.com/docs/en/api/versioning?sdk=http).

- `"anthropic-beta": optional array of AnthropicBeta`

  Optional header to specify the beta version(s) you want to use.

  - `string`

  - `"computer-use-2024-10-22"`

  - `"computer-use-2025-01-24"`

  - `"output-128k-2025-02-19"`

  - `"mcp-client-2025-04-04"`

  - `"mcp-client-2025-11-20"`

  - `"dev-full-thinking-2025-05-14"`

  - `"interleaved-thinking-2025-05-14"`

  - `"code-execution-2025-05-22"`

  - `"context-1m-2025-08-07"`

  - `"context-management-2025-06-27"`

  - `"model-context-window-exceeded-2025-08-26"`

  - `"fast-mode-2026-02-01"`

  - `"output-300k-2026-03-24"`

  - `"user-profiles-2026-03-24"`

  - `"user-profiles-2026-08-18"`

  - `"user-profiles-2026-09-04"`

  - `"advisor-tool-2026-03-01"`

  - `"managed-agents-2026-04-01"`

  - `"dreaming-2026-04-21"`

  - `"thinking-token-count-2026-05-13"`

  - `"server-side-fallback-2026-06-01"`

  - `"server-side-fallback-2026-07-01"`

  - `"fallback-credit-2026-06-01"`

  - `"fallback-credit-2026-07-01"`

  - `"agent-memory-2026-07-22"`

  - `"mid-conversation-tool-changes-2026-07-01"`

  - `"compact-2026-01-12"`

  - `"computer-use-2025-11-24"`

  - `"mcp-tunnels-2026-06-22"`

  - `"structured-outputs-2025-11-13"`

  - `"task-budgets-2026-03-13"`

  - `"thinking-display-updates-2026-08-18"`

  - `"mid-conversation-output-config-2026-07-01"`

  - `"thinking-binding-controls-2026-08-01"`

  - `"mid-conversation-system-clear-at-2026-08-21"`

  - `"compact-2026-09-04"`

  - `"inline-tools-2026-09-15"`

  - `"mcp-client-2026-09-15"`

  - `"ce-plugins-2026-09-01"`

  - `"spend-limit-reads-2026-09-26"`

  - `"telemetry-destinations-2026-08-11"`

  - `"webhooks-2026-10-07"`

  - `"admin-user-sign-out-2026-10-08"`

  - `"message-threads-2026-08-12"`

  - `"analytics-usage-cost-2026-08-24"`

  - `"experimental-claude-tag-2026-10-21"`

  - `"admin-ip-allowlist-2026-10-22"`

  - `"ce-claude-code-managed-settings-2026-10-06"`

  - `"ce-connectors-2026-09-16"`

  - `"ce-project-tags-2026-10-09"`

  - `"efs-2026-10-01"`

  - `"google-managed-data-controls-2026-09-01"`

  - `"mcp-client-2026-11-21"`

  - `"platform-efs-attestation-2026-11-05"`

  - `"resumption-2026-10-08"`

  - `"thinking-display-titles-2026-12-01"`

  - `"user-profiles-billing-2026-10-01"`

- `"anthropic-workspace-id": optional string`

  Optional header to select the Workspace for this request. The value is a Workspace ID (for example, `wrkspc_011CZkZaBF1tNoB5wlCeusgy`).

  Only needed for credentials that can act on more than one Workspace. A credential that belongs to a specific Workspace may omit it; if sent, it must match that Workspace.

#### Body parameters

- `metadata: map[string]`

  Metadata patch. Set a key to a string to upsert it, or to null to delete it. Omit the field to preserve existing metadata.

#### Returns

- `BetaSelfHostedWork object`

  Work resource representing a unit of work in a self-hosted environment.

  Work items are queued when sessions are created or when long-dormant sessions
  receive new messages. The environment worker polls for work to execute in a
  self-hosted sandbox.

  - `type: "work"`

    The type of object (always 'work')

    default: work

  - `id: string`

    Work identifier (e.g., 'work_...')

  - `acknowledged_at: string or null`

    RFC 3339 timestamp when the work item was acknowledged and assigned to a self-hosted sandbox

  - `created_at: string`

    RFC 3339 timestamp when work was created

  - `data: BetaSessionWorkData`

    The actual work to be performed

    - `type: "session"`

      Type of work data

    - `id: string`

      Session identifier (e.g., 'session_...')

  - `environment_id: string`

    Environment identifier this work belongs to (e.g., `env_...`)

  - `latest_heartbeat_at: string or null`

    RFC 3339 timestamp of the most recent heartbeat

  - `metadata: map[string]`

    User-provided metadata key-value pairs associated with this work item

  - `secret: string or null`

    Credential payload used by the environment worker to execute this work item. May be populated when polling for work; null on all other retrieval paths.

  - `started_at: string or null`

    RFC 3339 timestamp when work execution started

  - `state: "queued" or "starting" or "active" or 2 more`

    Current state of the work item

    - `"queued"`

    - `"starting"`

    - `"active"`

    - `"stopping"`

    - `"stopped"`

  - `stop_requested_at: string or null`

    RFC 3339 timestamp when stop was requested

  - `stopped_at: string or null`

    RFC 3339 timestamp when work execution stopped

#### Errors

Any method can also return the general [HTTP errors](https://platform.claude.com/docs/en/api/errors?sdk=http).

Each code below is the value of `error.details.error_code` in the response body.

- `claude_code_key_creator_not_member` (HTTP status 400)

  The API key belongs to the Claude Code workspace, and the user who created it is no longer a member of the organization or of that workspace.

- `invalid_metadata` (HTTP status 400)

  `metadata` has too many keys, a key or value that is too long, or a reserved key. The message names each problem.

- `organization_on_hold` (HTTP status 400)

  Anthropic has disabled the organization for trust and safety reasons. An organization disabled for any other reason, such as billing, does not get this code. `appeal_url`, when present, is where the organization can appeal.

#### Example

```bash
curl https://api.anthropic.com/v1/environments/$ENVIRONMENT_ID/work/$WORK_ID \
    -H 'Content-Type: application/json' \
    -H 'anthropic-version: 2026-10-21' \
    -H 'anthropic-beta: managed-agents-2026-04-01' \
    -H "Authorization: Bearer $ANTHROPIC_API_KEY" \
    -d '{
          "metadata": {
            "foo": "string"
          }
        }'
```

##### Response (200)

```json
{
  "id": "id",
  "acknowledged_at": "acknowledged_at",
  "created_at": "created_at",
  "data": {
    "id": "id",
    "type": "session"
  },
  "environment_id": "environment_id",
  "latest_heartbeat_at": "latest_heartbeat_at",
  "metadata": {
    "foo": "string"
  },
  "secret": "secret",
  "started_at": "started_at",
  "state": "queued",
  "stop_requested_at": "stop_requested_at",
  "stopped_at": "stopped_at",
  "type": "work"
}
```

#### Example (Claude Platform on AWS)

```bash
curl https://aws-external-anthropic.$AWS_REGION.api.aws/v1/environments/$ENVIRONMENT_ID/work/$WORK_ID \
    -H 'Content-Type: application/json' \
    -H 'anthropic-version: 2026-10-21' \
    -H 'anthropic-beta: managed-agents-2026-04-01' \
    --aws-sigv4 "aws:amz:$AWS_REGION:aws-external-anthropic" \
    --user "$AWS_ACCESS_KEY_ID:$AWS_SECRET_ACCESS_KEY" \
    -H "x-amz-security-token: $AWS_SESSION_TOKEN" \
    -H "anthropic-workspace-id: $ANTHROPIC_AWS_WORKSPACE_ID" \
    -d '{
          "metadata": {
            "foo": "string"
          }
        }'
```

#### Example (Google Cloud, Anthropic managed)

```bash
curl https://claude.googleapis.com/v1/projects/$ANTHROPIC_GOOGLE_CLOUD_PROJECT/locations/global/workspaces/$ANTHROPIC_GOOGLE_CLOUD_WORKSPACE_ID/invoke/v1/environments/$ENVIRONMENT_ID/work/$WORK_ID \
    -H 'Content-Type: application/json' \
    -H 'anthropic-version: 2026-10-21' \
    -H 'anthropic-beta: managed-agents-2026-04-01' \
    -H "Authorization: Bearer $(gcloud auth application-default print-access-token)" \
    -d '{
          "metadata": {
            "foo": "string"
          }
        }'
```

### Get Queue Statistics

**GET** `/v1/environments/{environment_id}/work/stats`

Get statistics about the work queue for an environment.

#### Path parameters

- `environment_id: string`

#### Headers

- `"anthropic-version": optional string`

  The version of the Claude API you want to use.

  Read more about versioning and our version history [here](https://platform.claude.com/docs/en/api/versioning?sdk=http).

- `"anthropic-beta": optional array of AnthropicBeta`

  Optional header to specify the beta version(s) you want to use.

  - `string`

  - `"computer-use-2024-10-22"`

  - `"computer-use-2025-01-24"`

  - `"output-128k-2025-02-19"`

  - `"mcp-client-2025-04-04"`

  - `"mcp-client-2025-11-20"`

  - `"dev-full-thinking-2025-05-14"`

  - `"interleaved-thinking-2025-05-14"`

  - `"code-execution-2025-05-22"`

  - `"context-1m-2025-08-07"`

  - `"context-management-2025-06-27"`

  - `"model-context-window-exceeded-2025-08-26"`

  - `"fast-mode-2026-02-01"`

  - `"output-300k-2026-03-24"`

  - `"user-profiles-2026-03-24"`

  - `"user-profiles-2026-08-18"`

  - `"user-profiles-2026-09-04"`

  - `"advisor-tool-2026-03-01"`

  - `"managed-agents-2026-04-01"`

  - `"dreaming-2026-04-21"`

  - `"thinking-token-count-2026-05-13"`

  - `"server-side-fallback-2026-06-01"`

  - `"server-side-fallback-2026-07-01"`

  - `"fallback-credit-2026-06-01"`

  - `"fallback-credit-2026-07-01"`

  - `"agent-memory-2026-07-22"`

  - `"mid-conversation-tool-changes-2026-07-01"`

  - `"compact-2026-01-12"`

  - `"computer-use-2025-11-24"`

  - `"mcp-tunnels-2026-06-22"`

  - `"structured-outputs-2025-11-13"`

  - `"task-budgets-2026-03-13"`

  - `"thinking-display-updates-2026-08-18"`

  - `"mid-conversation-output-config-2026-07-01"`

  - `"thinking-binding-controls-2026-08-01"`

  - `"mid-conversation-system-clear-at-2026-08-21"`

  - `"compact-2026-09-04"`

  - `"inline-tools-2026-09-15"`

  - `"mcp-client-2026-09-15"`

  - `"ce-plugins-2026-09-01"`

  - `"spend-limit-reads-2026-09-26"`

  - `"telemetry-destinations-2026-08-11"`

  - `"webhooks-2026-10-07"`

  - `"admin-user-sign-out-2026-10-08"`

  - `"message-threads-2026-08-12"`

  - `"analytics-usage-cost-2026-08-24"`

  - `"experimental-claude-tag-2026-10-21"`

  - `"admin-ip-allowlist-2026-10-22"`

  - `"ce-claude-code-managed-settings-2026-10-06"`

  - `"ce-connectors-2026-09-16"`

  - `"ce-project-tags-2026-10-09"`

  - `"efs-2026-10-01"`

  - `"google-managed-data-controls-2026-09-01"`

  - `"mcp-client-2026-11-21"`

  - `"platform-efs-attestation-2026-11-05"`

  - `"resumption-2026-10-08"`

  - `"thinking-display-titles-2026-12-01"`

  - `"user-profiles-billing-2026-10-01"`

- `"anthropic-workspace-id": optional string`

  Optional header to select the Workspace for this request. The value is a Workspace ID (for example, `wrkspc_011CZkZaBF1tNoB5wlCeusgy`).

  Only needed for credentials that can act on more than one Workspace. A credential that belongs to a specific Workspace may omit it; if sent, it must match that Workspace.

#### Returns

- `BetaSelfHostedWorkQueueStats object`

  Statistics about the work queue for an environment.

  - `type: "work_queue_stats"`

    The type of object

    default: work_queue_stats

  - `depth: number`

    Number of work items waiting to be picked up

  - `oldest_queued_at: string or null`

    RFC 3339 timestamp of oldest item in the work stream (includes both queued and pending items), null if stream empty

  - `pending: number`

    Number of work items being processed (polled but not acknowledged)

    default: 0

  - `workers_polling: number or null`

    Number of workers that have polled for work in the last 30 seconds. Requires worker_id to be sent with poll requests.

#### Errors

Any method can also return the general [HTTP errors](https://platform.claude.com/docs/en/api/errors?sdk=http).

Each code below is the value of `error.details.error_code` in the response body.

- `claude_code_key_creator_not_member` (HTTP status 400)

  The API key belongs to the Claude Code workspace, and the user who created it is no longer a member of the organization or of that workspace.

- `organization_on_hold` (HTTP status 400)

  Anthropic has disabled the organization for trust and safety reasons. An organization disabled for any other reason, such as billing, does not get this code. `appeal_url`, when present, is where the organization can appeal.

#### Example

```bash
curl https://api.anthropic.com/v1/environments/$ENVIRONMENT_ID/work/stats \
    -H 'anthropic-version: 2026-10-21' \
    -H 'anthropic-beta: managed-agents-2026-04-01' \
    -H "Authorization: Bearer $ANTHROPIC_API_KEY"
```

##### Response (200)

```json
{
  "depth": 0,
  "oldest_queued_at": "oldest_queued_at",
  "pending": 0,
  "type": "work_queue_stats",
  "workers_polling": 0
}
```

#### Example (Claude Platform on AWS)

```bash
curl https://aws-external-anthropic.$AWS_REGION.api.aws/v1/environments/$ENVIRONMENT_ID/work/stats \
    -H 'anthropic-version: 2026-10-21' \
    -H 'anthropic-beta: managed-agents-2026-04-01' \
    --aws-sigv4 "aws:amz:$AWS_REGION:aws-external-anthropic" \
    --user "$AWS_ACCESS_KEY_ID:$AWS_SECRET_ACCESS_KEY" \
    -H "x-amz-security-token: $AWS_SESSION_TOKEN" \
    -H "anthropic-workspace-id: $ANTHROPIC_AWS_WORKSPACE_ID"
```

#### Example (Google Cloud, Anthropic managed)

```bash
curl https://claude.googleapis.com/v1/projects/$ANTHROPIC_GOOGLE_CLOUD_PROJECT/locations/global/workspaces/$ANTHROPIC_GOOGLE_CLOUD_WORKSPACE_ID/invoke/v1/environments/$ENVIRONMENT_ID/work/stats \
    -H 'anthropic-version: 2026-10-21' \
    -H 'anthropic-beta: managed-agents-2026-04-01' \
    -H "Authorization: Bearer $(gcloud auth application-default print-access-token)"
```