---
title: Events (Amazon Bedrock)
url: https://platform.claude.com/docs/en/api/beta/bedrock/sessions/events
---

# Events (Amazon Bedrock)

## List Events

**GET** `/anthropic/v1/sessions/{session_id}/events`

Lists the session's events. The result of a built-in tool call can be a `user.tool_result` event or an `agent.tool_result` event, so handle both.

### Path parameters

- `session_id: string`

  Session ID to list events for.

### Query parameters

- `"created_at[gt]": optional string`

  Return events created after this time (exclusive). Compared against the event's `processed_at` value.

  format: date-time

- `"created_at[gte]": optional string`

  Return events created at or after this time (inclusive). Compared against the event's `processed_at` value.

  format: date-time

- `"created_at[lt]": optional string`

  Return events created before this time (exclusive). Compared against the event's `processed_at` value.

  format: date-time

- `"created_at[lte]": optional string`

  Return events created at or before this time (inclusive). Compared against the event's `processed_at` value.

  format: date-time

- `limit: optional number`

  Maximum results per page. Default 1000, maximum 1000.

  format: int32, maximum: 1000

- `order: optional "asc" or "desc"`

  Sort direction for results, ordered by the event's `processed_at`. Defaults to `asc` (chronological).

  - `"asc"`

  - `"desc"`

- `page: optional string`

  Opaque pagination cursor from a previous response's `next_page`.

- `"types[]": optional array of BetaManagedAgentsBedrockSessionEventType`

  Filter by event type. Values match the `type` field on returned events (for example, `user.message` or `agent.tool_use`). Omit to return all event types. If the service does not support MCP elicitation, a request that names `agent.mcp_elicitation` or `user.mcp_elicitation_response` fails with a 400 error. Send the request again without those types.

  - `"user.message"`

  - `"user.interrupt"`

  - `"user.tool_confirmation"`

  - `"user.custom_tool_result"`

  - `"user.define_outcome"`

  - `"user.tool_result"`

  - `"system.message"`

  - `"agent.custom_tool_use"`

  - `"agent.message"`

  - `"agent.thinking"`

  - `"agent.mcp_tool_use"`

  - `"agent.mcp_tool_result"`

  - `"agent.tool_use"`

  - `"agent.tool_result"`

  - `"agent.thread_message_received"`

  - `"agent.thread_message_sent"`

  - `"agent.thread_context_compacted"`

  - `"session.error"`

  - `"session.status_rescheduled"`

  - `"session.status_running"`

  - `"session.status_idle"`

  - `"session.status_terminated"`

  - `"session.thread_created"`

  - `"session.thread_status_running"`

  - `"session.thread_status_idle"`

  - `"session.thread_status_terminated"`

  - `"session.thread_status_rescheduled"`

  - `"session.updated"`

  - `"session.usage"`

  - `"agent.mcp_elicitation"`

  - `"user.mcp_elicitation_response"`

  - `"span.model_request_start"`

  - `"span.model_request_end"`

  - `"span.outcome_evaluation_start"`

  - `"span.outcome_evaluation_ongoing"`

  - `"span.outcome_evaluation_end"`

### Headers

- `"anthropic-version": optional string`

  The version of the Claude API you want to use.

  Read more about versioning and our version history [here](https://platform.claude.com/docs/en/api/versioning?sdk=http).

- `"anthropic-beta": optional array of AnthropicBeta`

  This endpoint is in beta: requests must send `managed-agents-2026-04-01` in this header.

  - `string`

  - `"computer-use-2024-10-22"`

  - `"computer-use-2025-01-24"`

  - `"output-128k-2025-02-19"`

  - `"mcp-client-2025-04-04"`

  - `"mcp-client-2025-11-20"`

  - `"dev-full-thinking-2025-05-14"`

  - `"interleaved-thinking-2025-05-14"`

  - `"code-execution-2025-05-22"`

  - `"context-1m-2025-08-07"`

  - `"context-management-2025-06-27"`

  - `"model-context-window-exceeded-2025-08-26"`

  - `"fast-mode-2026-02-01"`

  - `"output-300k-2026-03-24"`

  - `"user-profiles-2026-03-24"`

  - `"user-profiles-2026-08-18"`

  - `"user-profiles-2026-09-04"`

  - `"advisor-tool-2026-03-01"`

  - `"managed-agents-2026-04-01"`

  - `"dreaming-2026-04-21"`

  - `"thinking-token-count-2026-05-13"`

  - `"server-side-fallback-2026-06-01"`

  - `"server-side-fallback-2026-07-01"`

  - `"fallback-credit-2026-06-01"`

  - `"fallback-credit-2026-07-01"`

  - `"agent-memory-2026-07-22"`

  - `"mid-conversation-tool-changes-2026-07-01"`

  - `"compact-2026-01-12"`

  - `"computer-use-2025-11-24"`

  - `"mcp-tunnels-2026-06-22"`

  - `"structured-outputs-2025-11-13"`

  - `"task-budgets-2026-03-13"`

  - `"thinking-display-updates-2026-08-18"`

  - `"mid-conversation-output-config-2026-07-01"`

  - `"thinking-binding-controls-2026-08-01"`

  - `"mid-conversation-system-clear-at-2026-08-21"`

  - `"compact-2026-09-04"`

  - `"inline-tools-2026-09-15"`

  - `"mcp-client-2026-09-15"`

  - `"ce-plugins-2026-09-01"`

  - `"spend-limit-reads-2026-09-26"`

  - `"telemetry-destinations-2026-08-11"`

  - `"webhooks-2026-10-07"`

  - `"admin-user-sign-out-2026-10-08"`

  - `"message-threads-2026-08-12"`

  - `"analytics-usage-cost-2026-08-24"`

  - `"experimental-claude-tag-2026-10-21"`

  - `"admin-ip-allowlist-2026-10-22"`

  - `"ce-claude-code-managed-settings-2026-10-06"`

  - `"ce-connectors-2026-09-16"`

  - `"ce-project-tags-2026-10-09"`

  - `"efs-2026-10-01"`

  - `"google-managed-data-controls-2026-09-01"`

  - `"mcp-client-2026-11-21"`

  - `"platform-efs-attestation-2026-11-05"`

  - `"resumption-2026-10-08"`

  - `"thinking-display-titles-2026-12-01"`

  - `"user-profiles-billing-2026-10-01"`

### Returns

- `data: array of BetaManagedAgentsBedrockSessionEvent`

  Events for the session, ordered by `processed_at`.

  - `BetaManagedAgentsBedrockUserMessageEvent object`

    A user message event in the session conversation.

    - `type: "user.message"`

    - `id: string`

      Unique identifier for this event.

      pattern: ^sevt_(local_)?01[1-9A-HJ-NP-Za-km-z]{22}$

    - `content: array of BetaManagedAgentsTextBlock or BetaManagedAgentsImageBlock or BetaManagedAgentsDocumentBlock or BetaManagedAgentsRedactedBlock`

      Array of content blocks comprising the user message.

      - `BetaManagedAgentsTextBlock object`

        Regular text content.

        - `type: "text"`

        - `text: string`

          The text content.

          minLength: 1

      - `BetaManagedAgentsImageBlock object`

        Image content specified directly as base64 data or as a reference via a URL.

        - `type: "image"`

        - `source: BetaManagedAgentsBase64ImageSource or BetaManagedAgentsURLImageSource or BetaManagedAgentsFileImageSource`

          The source of the image data.

          - `BetaManagedAgentsBase64ImageSource object`

            Base64-encoded image data.

            - `type: "base64"`

            - `data: string`

              Base64-encoded image data.

              minLength: 1

            - `media_type: string`

              MIME type of the image (e.g., "image/png", "image/jpeg", "image/gif", "image/webp").

              minLength: 1

          - `BetaManagedAgentsURLImageSource object`

            Image referenced by URL.

            - `type: "url"`

            - `url: string`

              URL of the image to fetch.

              minLength: 1

          - `BetaManagedAgentsFileImageSource object`

            Image referenced by file ID.

            - `type: "file"`

            - `file_id: string`

              ID of a previously uploaded file.

              minLength: 1

      - `BetaManagedAgentsDocumentBlock object`

        Document content, either specified directly as base64 data, as text, or as a reference via a URL.

        - `type: "document"`

        - `source: BetaManagedAgentsBase64DocumentSource or BetaManagedAgentsPlainTextDocumentSource or BetaManagedAgentsURLDocumentSource or BetaManagedAgentsFileDocumentSource`

          The source of the document data.

          - `BetaManagedAgentsBase64DocumentSource object`

            Base64-encoded document data.

            - `type: "base64"`

            - `data: string`

              Base64-encoded document data.

              minLength: 1

            - `media_type: string`

              MIME type of the document (e.g., "application/pdf").

              minLength: 1

          - `BetaManagedAgentsPlainTextDocumentSource object`

            Plain text document content.

            - `type: "text"`

            - `data: string`

              The plain text content.

              minLength: 1

            - `media_type: "text/plain"`

              MIME type of the text content. Must be "text/plain".

          - `BetaManagedAgentsURLDocumentSource object`

            Document referenced by URL.

            - `type: "url"`

            - `url: string`

              URL of the document to fetch.

              minLength: 1

          - `BetaManagedAgentsFileDocumentSource object`

            Document referenced by file ID.

            - `type: "file"`

            - `file_id: string`

              ID of a previously uploaded file.

              minLength: 1

        - `context: optional string or null`

          Additional context about the document for the model.

        - `title: optional string or null`

          The title of the document.

      - `BetaManagedAgentsRedactedBlock object`

        Placeholder for content withheld by Anthropic model policy.

        - `type: "redacted"`

    - `sent_by: BetaManagedAgentsCallerIdentity or null`

      The caller that sent this event. Null when no sender was recorded.

      - `BetaManagedAgentsPersonActor object`

        A person who signed in through an identity provider.

        - `type: "person_actor"`

        - `issuer: string`

          The person's identity provider.

          maxLength: 512

        - `subject: string`

          The person's subject at that identity provider.

          maxLength: 1024

      - `BetaManagedAgentsRoleActor object`

        An IAM role.

        - `type: "role_actor"`

        - `arn: string`

          The IAM role's ARN.

          maxLength: 768

        - `role_id: string`

          The IAM role's unique ID.

          maxLength: 128

      - `BetaManagedAgentsIAMUserActor object`

        An IAM user.

        - `type: "iam_user_actor"`

        - `arn: string`

          The IAM user's ARN at the time of the request. Renaming the user changes its ARN and not its ID.

          maxLength: 768

        - `iam_user_id: string`

          The IAM user's unique ID.

          maxLength: 128

      - `BetaManagedAgentsRootUserActor object`

        The root user of an AWS account.

        - `type: "root_user_actor"`

        - `arn: string`

          The root user's ARN.

          maxLength: 768

    - `processed_at: optional string`

      Timestamp when the agent finished processing this message. Omitted while the event is queued.

      format: date-time

  - `BetaManagedAgentsBedrockUserInterruptEvent object`

    An interrupt event that pauses agent execution and returns control to the user.

    - `type: "user.interrupt"`

    - `id: string`

      Unique identifier for this event.

      pattern: ^sevt_(local_)?01[1-9A-HJ-NP-Za-km-z]{22}$

    - `sent_by: BetaManagedAgentsCallerIdentity or null`

      The caller that sent this event. Null when no sender was recorded.

    - `processed_at: optional string`

      Timestamp when the interrupt was processed. Omitted while the event is queued.

      format: date-time

    - `session_thread_id: optional string`

      If absent, interrupts every non-archived thread in a multiagent session (or the primary alone in a single-agent session). If present, interrupts only the named thread.

      pattern: ^sthr_(local_)?01[1-9A-HJ-NP-Za-km-z]{22}$

  - `BetaManagedAgentsBedrockUserToolConfirmationEvent object`

    A tool confirmation event that approves or denies a pending tool execution.

    - `type: "user.tool_confirmation"`

    - `id: string`

      Unique identifier for this event.

      pattern: ^sevt_(local_)?01[1-9A-HJ-NP-Za-km-z]{22}$

    - `result: "allow" or "deny"`

      The confirmation result: 'allow' or 'deny'.

      - `"allow"`

      - `"deny"`

    - `sent_by: BetaManagedAgentsCallerIdentity or null`

      The caller that sent this event. Null when no sender was recorded.

    - `tool_use_id: string`

      The id of the `agent.tool_use`, `agent.mcp_tool_use` or `agent.custom_tool_use` event this confirmation answers. That event has `evaluated_permission` `ask`. A `session.status_idle` event's `stop_reason.event_ids` field can also list the id, but that event can come much later, or never.

      pattern: ^(sevt_|toolu_)[A-Za-z0-9_-]+$

    - `deny_message: optional string`

      Message providing context for a 'deny' decision.

    - `processed_at: optional string`

      Timestamp when the confirmation was processed. Omitted while the event is queued.

      format: date-time

    - `session_thread_id: optional string`

      Set by the server to the subagent thread this confirmation was routed to. Omitted when it was routed to the primary thread.

      pattern: ^sthr_(local_)?01[1-9A-HJ-NP-Za-km-z]{22}$

  - `BetaManagedAgentsBedrockUserCustomToolResultEvent object`

    Event sent by the client providing the result of a custom tool execution.

    - `type: "user.custom_tool_result"`

    - `id: string`

      Unique identifier for this event.

      pattern: ^sevt_(local_)?01[1-9A-HJ-NP-Za-km-z]{22}$

    - `custom_tool_use_id: string`

      The id of the `agent.custom_tool_use` event this result corresponds to. A `session.status_idle` event's `stop_reason.event_ids` field can also list the id, but that event can come much later, or never.

    - `sent_by: BetaManagedAgentsCallerIdentity or null`

      The caller that sent this event. Null when no sender was recorded.

    - `content: optional array of BetaManagedAgentsTextBlock or BetaManagedAgentsImageBlock or BetaManagedAgentsDocumentBlock or BetaManagedAgentsSearchResultBlock`

      The result content returned by the tool.

      - `BetaManagedAgentsTextBlock object`

        Regular text content.

      - `BetaManagedAgentsImageBlock object`

        Image content specified directly as base64 data or as a reference via a URL.

      - `BetaManagedAgentsDocumentBlock object`

        Document content, either specified directly as base64 data, as text, or as a reference via a URL.

      - `BetaManagedAgentsSearchResultBlock object`

        A block containing a web search result.

        - `type: "search_result"`

        - `citations: BetaManagedAgentsSearchResultCitations`

          Citation settings for this search result.

          - `enabled: boolean`

            Whether citations are enabled for this search result.

        - `content: array of BetaManagedAgentsSearchResultContent`

          Array of text content blocks from the search result.

          - `type: "text"`

          - `text: string`

            The text content.

            minLength: 1

        - `source: string`

          The URL source of the search result.

          minLength: 1

        - `title: string`

          The title of the search result.

          minLength: 1

    - `is_error: optional boolean`

      Whether the tool execution resulted in an error.

    - `processed_at: optional string`

      Timestamp when this result was processed. Omitted while the event is queued.

      format: date-time

    - `session_thread_id: optional string`

      Set by the server to the subagent thread this result was routed to. Omitted when it was routed to the primary thread.

      pattern: ^sthr_(local_)?01[1-9A-HJ-NP-Za-km-z]{22}$

  - `BetaManagedAgentsBedrockUserDefineOutcomeEvent object`

    A stored `user.define_outcome` event. It holds the server-generated `outcome_id` that the `span.outcome_evaluation_*` events reference. Amazon Bedrock does not support outcomes: a request that sends this event fails with a 400 error. When the error has details, `error.details.error_code` is `feature_unsupported_on_platform`.

    - `type: "user.define_outcome"`

    - `id: string`

      Unique identifier for this event.

      pattern: ^sevt_(local_)?01[1-9A-HJ-NP-Za-km-z]{22}$

    - `description: string`

      What the agent should produce. Copied from the input event.

    - `max_iterations: number or null`

      Evaluate-then-revise cycles before giving up. Null when the input event set none.

      format: int32

    - `outcome_id: string`

      Server-generated `outc_` ID for this outcome. Referenced by `span.outcome_evaluation_*` events and the session's `outcome_evaluations` list.

      pattern: ^outc_(local_)?01[1-9A-HJ-NP-Za-km-z]{22}$

    - `processed_at: string`

      The arrival time while the outcome waits, then the time the server processed the event.

      format: date-time

    - `rubric: BetaManagedAgentsFileRubric or BetaManagedAgentsTextRubric`

      How to grade the outcome.

      - `BetaManagedAgentsFileRubric object`

        Rubric referenced by a file uploaded via the Files API.

        - `type: "file"`

        - `file_id: string`

          ID of the rubric file.

      - `BetaManagedAgentsTextRubric object`

        Rubric content provided inline as text.

        - `type: "text"`

        - `content: string`

          Rubric content. Plain text or markdown — the grader treats it as freeform text.

    - `sent_by: BetaManagedAgentsCallerIdentity or null`

      The caller that sent this event. Null when no sender was recorded.

  - `BetaManagedAgentsUserToolResultEvent object`

    Event sent by the client providing the result of an agent-toolset tool execution. Only valid on `self_hosted` environments, where sandbox-routed tools are executed by the client rather than the server.

    - `type: "user.tool_result"`

    - `id: string`

      Unique identifier for this event.

    - `tool_use_id: string`

      The id of the `agent.tool_use` event this result corresponds to, which can be found in the last `session.status_idle` [event's](https://platform.claude.com/docs/en/api/beta/sessions/events/list?sdk=http#beta_managed_agents_session_requires_action.event_ids) `stop_reason.event_ids` field. If the session has `async_tools` enabled, the session may never enter the idle state, so watch for `agent.tool_use` events and not session status. Run a call only if its `evaluated_permission` is `allow`, or after a `user.tool_confirmation` allows it.

    - `content: optional array of BetaManagedAgentsTextBlock or BetaManagedAgentsImageBlock or BetaManagedAgentsDocumentBlock or BetaManagedAgentsSearchResultBlock`

      The result content returned by the tool.

      - `BetaManagedAgentsTextBlock object`

        Regular text content.

      - `BetaManagedAgentsImageBlock object`

        Image content specified directly as base64 data or as a reference via a URL.

      - `BetaManagedAgentsDocumentBlock object`

        Document content, either specified directly as base64 data, as text, or as a reference via a URL.

      - `BetaManagedAgentsSearchResultBlock object`

        A block containing a web search result.

    - `is_error: optional boolean or null`

      Whether the tool execution resulted in an error.

    - `processed_at: optional string or null`

      Timestamp when this result was processed.

      format: date-time

    - `session_thread_id: optional string or null`

      Set by the server to the subagent thread this result was routed to. Omitted when it was routed to the primary thread.

  - `BetaManagedAgentsBedrockSystemMessageEvent object`

    A mid-conversation system message event. Carries system-role content that is appended to the session as a `role: "system"` turn.

    - `type: "system.message"`

    - `id: string`

      Unique identifier for this event.

      pattern: ^sevt_(local_)?01[1-9A-HJ-NP-Za-km-z]{22}$

    - `content: array of BetaManagedAgentsSystemContentBlock`

      System content blocks. Text-only.

      - `type: "text"`

      - `text: string`

        The text content.

        minLength: 1

    - `sent_by: BetaManagedAgentsCallerIdentity or null`

      The caller that sent this event. Null when no sender was recorded.

    - `processed_at: optional string`

      Timestamp when this system message was processed. Omitted while the event is queued.

      format: date-time

  - `BetaManagedAgentsAgentCustomToolUseEvent object`

    Event emitted when the agent calls a custom tool. When `evaluated_permission` is present, act on it as soon as this event arrives, without waiting for `session.status_idle`: on `allow`, run the tool and send `user.custom_tool_result`; on `ask`, send `user.tool_confirmation`; on `deny`, do not run the tool. The session stays `running` while it has other work to do, so an idle event for this call can come much later, or never. When `evaluated_permission` is absent, no decision is shown and the server may have refused the call: run it only once a `session.status_idle` lists its id in `stop_reason.event_ids`, even if that takes a long time or never happens. In either case, the server can close a call before the client answers it, for example at an interrupt: a result for this event's id that the client did not send then appears on the thread that made the call. The call is then over: do not start the tool, stop it if it is running, and send nothing more for this id.

    - `type: "agent.custom_tool_use"`

    - `id: string`

      Unique identifier for this event.

    - `input: map[unknown]`

      Input parameters for the tool call.

    - `name: string`

      Name of the custom tool being called.

    - `processed_at: string`

      Timestamp when this tool use was processed.

      format: date-time

    - `evaluated_permission: optional BetaManagedAgentsAgentEvaluatedPermission`

      The server's permission decision for this call. allow: the call waits for the client to run the tool and send `user.custom_tool_result`. ask: the call waits for a `user.tool_confirmation` naming this event's id; if the client allows the call, it then runs the tool and sends `user.custom_tool_result` for the same id, and no new `agent.custom_tool_use` event comes for it. deny: the call is not for the client to run; the server closes it with an error result itself, and any result the client sends for this id has no effect. Can be absent, for example on events recorded before custom tools carried a permission policy. An absent value is not a decision, and the server may have refused the call: run such a call only once a `session.status_idle` lists its id in `stop_reason.event_ids`. If `evaluated_permission` is present, do not wait for an idle event.

      - `"allow"`

      - `"ask"`

      - `"deny"`

    - `evaluation: optional BetaManagedAgentsAgentToolEvaluation`

      Which resolved permission_policy produced evaluated_permission: always_allow, always_ask, or auto (with the server's per-invocation judgement). Absent when evaluated_permission is absent, and when the server refused the call before any policy applied (for example, the tool was removed from the session); such a refusal has evaluated_permission deny.

      - `BetaManagedAgentsAgentToolEvaluationAlwaysAllow object`

        The resolved permission_policy was always_allow; accompanies evaluated_permission "allow".

        - `type: "always_allow"`

      - `BetaManagedAgentsAgentToolEvaluationAlwaysAsk object`

        The resolved permission_policy was always_ask; accompanies evaluated_permission "ask".

        - `type: "always_ask"`

      - `BetaManagedAgentsAgentToolEvaluationAuto object`

        The resolved permission_policy was auto: the server judged this invocation individually.

        - `type: "auto"`

        - `evaluated_permission: BetaManagedAgentsAgentAutoEvaluatedPermission`

          The server's judgement for this invocation.

          - `BetaManagedAgentsAgentAutoEvaluatedPermissionAllow object`

            The server judged the invocation safe to execute without client approval.

            - `type: "allow"`

          - `BetaManagedAgentsAgentAutoEvaluatedPermissionAsk object`

            The server reached no judgement; the invocation is held for client approval.

            - `type: "ask"`

            - `reason_code: string`

              The judgement's grounds in registry-bound terms, for client branching and audit rather than end-user display. Open registry; currently "indeterminate" (no judgement was reached). Clients must tolerate values outside this set.

              maxLength: 64

          - `BetaManagedAgentsAgentAutoEvaluatedPermissionDeny object`

            The server judged the invocation high-risk, or reached no judgement and did not hold it for client approval (for example, because the organization is out of credits or has reached a spend limit): it is not executed, and an error tool result is appended in its place.

            - `type: "deny"`

            - `reason_code: string`

              The judgement's grounds in registry-bound terms. Open registry; currently "high_risk" (judged high-risk; the call does not run) and "indeterminate" (no judgement was reached; the call does not run). Clients must tolerate values outside this set.

              maxLength: 64

    - `session_thread_id: optional string or null`

      When set, this event was cross-posted from a subagent's thread to surface its custom tool use on the primary thread's stream. Empty on the thread's own events. Informational only: the server routes the matching `user.custom_tool_result` by `custom_tool_use_id`, so clients do not send it back.

  - `BetaManagedAgentsAgentMessageEvent object`

    An agent response event in the session conversation.

    - `type: "agent.message"`

    - `id: string`

      Unique identifier for this event.

    - `content: array of BetaManagedAgentsTextBlock or BetaManagedAgentsRedactedBlock`

      Array of text blocks comprising the agent response.

      - `BetaManagedAgentsTextBlock object`

        Regular text content.

      - `BetaManagedAgentsRedactedBlock object`

        Placeholder for content withheld by Anthropic model policy.

    - `processed_at: string`

      Timestamp when this response was generated.

      format: date-time

  - `BetaManagedAgentsAgentThinkingEvent object`

    Indicates the agent is making forward progress via extended thinking. A progress signal, not a content carrier.

    - `type: "agent.thinking"`

    - `id: string`

      Unique identifier for this event.

    - `processed_at: string`

      Timestamp when this thinking was produced.

      format: date-time

  - `BetaManagedAgentsAgentMCPToolUseEvent object`

    Event emitted when the agent invokes a tool provided by an MCP server.

    - `type: "agent.mcp_tool_use"`

    - `id: string`

      Unique identifier for this event.

    - `input: map[unknown]`

      Input parameters for the tool call.

    - `mcp_server_name: string`

      Name of the MCP server providing the tool.

    - `name: string`

      Name of the MCP tool being used.

    - `processed_at: string`

      Timestamp when this event was processed.

      format: date-time

    - `evaluated_permission: optional BetaManagedAgentsAgentEvaluatedPermission`

      The evaluated permission policy for this tool invocation.

    - `evaluation: optional BetaManagedAgentsAgentToolEvaluation`

      Which resolved permission_policy produced evaluated_permission: always_allow, always_ask, or auto (with the server's per-invocation judgement). Absent only when the server refused the call before any policy applied (for example, the named tool is not enabled in the session); such a refusal has evaluated_permission deny. An event recorded before this field existed reads as the arm its evaluated_permission implies (always_allow for allow, always_ask for ask).

    - `session_thread_id: optional string or null`

      When set, this event was cross-posted from a subagent's thread to surface its permission request on the primary thread's stream. Empty on the thread's own events. Informational only: the server routes the matching `user.tool_confirmation` by `tool_use_id`, so clients do not send it back.

  - `BetaManagedAgentsBedrockAgentMCPToolResultEvent object`

    Event representing the result of an MCP tool execution.

    - `type: "agent.mcp_tool_result"`

    - `id: string`

      Unique identifier for this event.

      pattern: ^sevt_(local_)?01[1-9A-HJ-NP-Za-km-z]{22}$

    - `content: array of BetaManagedAgentsTextBlock or BetaManagedAgentsImageBlock or BetaManagedAgentsDocumentBlock or BetaManagedAgentsSearchResultBlock`

      The result content returned by the tool.

      - `BetaManagedAgentsTextBlock object`

        Regular text content.

      - `BetaManagedAgentsImageBlock object`

        Image content specified directly as base64 data or as a reference via a URL.

      - `BetaManagedAgentsDocumentBlock object`

        Document content, either specified directly as base64 data, as text, or as a reference via a URL.

      - `BetaManagedAgentsSearchResultBlock object`

        A block containing a web search result.

    - `is_error: boolean`

      Whether the tool execution resulted in an error.

    - `mcp_tool_use_id: string`

      The id of the `agent.mcp_tool_use` event this result corresponds to.

      pattern: ^sevt_(local_)?01[1-9A-HJ-NP-Za-km-z]{22}$

    - `processed_at: string or null`

      Timestamp when this event was processed. Null while the result is queued.

      format: date-time

  - `BetaManagedAgentsAgentToolUseEvent object`

    Event emitted when the agent invokes a built-in agent tool.

    - `type: "agent.tool_use"`

    - `id: string`

      Unique identifier for this event.

    - `input: map[unknown]`

      Input parameters for the tool call.

    - `name: string`

      Name of the agent tool being used.

    - `processed_at: string`

      Timestamp when this event was processed.

      format: date-time

    - `evaluated_permission: optional BetaManagedAgentsAgentEvaluatedPermission`

      The evaluated permission policy for this tool invocation.

    - `evaluation: optional BetaManagedAgentsAgentToolEvaluation`

      Which resolved permission_policy produced evaluated_permission: always_allow, always_ask, or auto (with the server's per-invocation judgement). Absent only when the server refused the call before any policy applied (for example, the named tool is not enabled in the session); such a refusal has evaluated_permission deny. An event recorded before this field existed reads as the arm its evaluated_permission implies (always_allow for allow, always_ask for ask).

    - `session_thread_id: optional string or null`

      When set, this event was cross-posted from a subagent's thread to surface its permission request on the primary thread's stream. Empty on the thread's own events. Informational only: the server routes the matching `user.tool_confirmation` or `user.tool_result` by `tool_use_id`, so clients do not send it back.

  - `BetaManagedAgentsBedrockAgentToolResultEvent object`

    The result of a tool call that the service ran or ended itself, such as a memory tool call, or a built-in tool call that was interrupted or denied. A call that goes to the sandbox normally gets a `user.tool_result` event instead, even when the sandbox does not start or stops answering. Clients cannot send either event.

    - `type: "agent.tool_result"`

    - `id: string`

      Unique identifier for this event.

      pattern: ^sevt_(local_)?01[1-9A-HJ-NP-Za-km-z]{22}$

    - `content: array of BetaManagedAgentsTextBlock or BetaManagedAgentsImageBlock or BetaManagedAgentsDocumentBlock or BetaManagedAgentsSearchResultBlock`

      The result content returned by the tool.

      - `BetaManagedAgentsTextBlock object`

        Regular text content.

      - `BetaManagedAgentsImageBlock object`

        Image content specified directly as base64 data or as a reference via a URL.

      - `BetaManagedAgentsDocumentBlock object`

        Document content, either specified directly as base64 data, as text, or as a reference via a URL.

      - `BetaManagedAgentsSearchResultBlock object`

        A block containing a web search result.

    - `is_error: boolean`

      Whether the tool execution resulted in an error.

    - `processed_at: string or null`

      Timestamp when this event was processed. Null while the result is queued.

      format: date-time

    - `tool_use_id: string`

      The id of the `agent.tool_use` event this result corresponds to.

      pattern: ^sevt_(local_)?01[1-9A-HJ-NP-Za-km-z]{22}$

  - `BetaManagedAgentsAgentThreadMessageReceivedEvent object`

    Delivery event written to the target thread's input stream when an agent-to-agent message arrives.

    - `type: "agent.thread_message_received"`

    - `id: string`

      Unique identifier for this event.

    - `content: array of BetaManagedAgentsTextBlock or BetaManagedAgentsImageBlock or BetaManagedAgentsDocumentBlock or BetaManagedAgentsRedactedBlock`

      Message content blocks.

      - `BetaManagedAgentsTextBlock object`

        Regular text content.

      - `BetaManagedAgentsImageBlock object`

        Image content specified directly as base64 data or as a reference via a URL.

      - `BetaManagedAgentsDocumentBlock object`

        Document content, either specified directly as base64 data, as text, or as a reference via a URL.

      - `BetaManagedAgentsRedactedBlock object`

        Placeholder for content withheld by Anthropic model policy.

    - `from_session_thread_id: string`

      Public `sthr_` ID of the thread that sent the message.

    - `processed_at: string`

      Timestamp when the message was received.

      format: date-time

    - `from_agent_name: optional string or null`

      Name of the callable agent this message came from. Absent when received from the primary agent.

  - `BetaManagedAgentsAgentThreadMessageSentEvent object`

    Observability event emitted to the sender's output stream when an agent-to-agent message is sent.

    - `type: "agent.thread_message_sent"`

    - `id: string`

      Unique identifier for this event.

    - `content: array of BetaManagedAgentsTextBlock or BetaManagedAgentsImageBlock or BetaManagedAgentsDocumentBlock or BetaManagedAgentsRedactedBlock`

      Message content blocks.

      - `BetaManagedAgentsTextBlock object`

        Regular text content.

      - `BetaManagedAgentsImageBlock object`

        Image content specified directly as base64 data or as a reference via a URL.

      - `BetaManagedAgentsDocumentBlock object`

        Document content, either specified directly as base64 data, as text, or as a reference via a URL.

      - `BetaManagedAgentsRedactedBlock object`

        Placeholder for content withheld by Anthropic model policy.

    - `processed_at: string`

      Timestamp when the message was sent.

      format: date-time

    - `to_session_thread_id: string`

      Public `sthr_` ID of the thread the message was sent to.

    - `to_agent_name: optional string or null`

      Name of the callable agent this message was sent to. Absent when sent to the primary agent.

  - `BetaManagedAgentsAgentThreadContextCompactedEvent object`

    Indicates that context compaction (summarization) occurred during the session.

    - `type: "agent.thread_context_compacted"`

    - `id: string`

      Unique identifier for this event.

    - `processed_at: string`

      Timestamp when compaction was processed.

      format: date-time

  - `BetaManagedAgentsBedrockSessionErrorEvent object`

    An error event indicating a problem occurred during session execution.

    - `type: "session.error"`

    - `id: string`

      Unique identifier for this event.

      pattern: ^sevt_(local_)?01[1-9A-HJ-NP-Za-km-z]{22}$

    - `error: BetaManagedAgentsUnknownErrorObject or BetaManagedAgentsModelOverloadedErrorObject or BetaManagedAgentsModelRateLimitedErrorObject or 11 more`

      - `BetaManagedAgentsUnknownErrorObject object`

        An unknown or unexpected error occurred during session execution. A fallback variant; clients that don't recognize a new error code can match on `retry_status` and `message` alone.

        - `type: "unknown_error"`

        - `message: string`

          Human-readable error description.

        - `retry_status: BetaManagedAgentsRetryStatusRetrying or BetaManagedAgentsRetryStatusExhausted or BetaManagedAgentsRetryStatusTerminal`

          What the client should do next.

          - `BetaManagedAgentsRetryStatusRetrying object`

            The server is retrying automatically. Client should wait; the same error type may fire again as retrying, then once as exhausted when the retry budget runs out.

            - `type: "retrying"`

          - `BetaManagedAgentsRetryStatusExhausted object`

            This turn is dead and the session returns to idle. Client may send a new prompt. User messages that the agent has not yet read stay queued for a later turn. If the session has `async_tools` enabled, it can stay `running` with no time limit. The client can send a new prompt before it goes idle, which can end open tool calls. It can also go idle with `requires_action` if a tool call still waits on the client.

            - `type: "exhausted"`

          - `BetaManagedAgentsRetryStatusTerminal object`

            The session encountered a terminal error and will transition to `terminated` state.

            - `type: "terminal"`

      - `BetaManagedAgentsModelOverloadedErrorObject object`

        The model is currently overloaded. Emitted after automatic retries are exhausted.

        - `type: "model_overloaded_error"`

        - `message: string`

          Human-readable error description.

        - `retry_status: BetaManagedAgentsRetryStatusRetrying or BetaManagedAgentsRetryStatusExhausted or BetaManagedAgentsRetryStatusTerminal`

          What the client should do next.

          - `BetaManagedAgentsRetryStatusRetrying object`

            The server is retrying automatically. Client should wait; the same error type may fire again as retrying, then once as exhausted when the retry budget runs out.

          - `BetaManagedAgentsRetryStatusExhausted object`

            This turn is dead and the session returns to idle. Client may send a new prompt. User messages that the agent has not yet read stay queued for a later turn. If the session has `async_tools` enabled, it can stay `running` with no time limit. The client can send a new prompt before it goes idle, which can end open tool calls. It can also go idle with `requires_action` if a tool call still waits on the client.

          - `BetaManagedAgentsRetryStatusTerminal object`

            The session encountered a terminal error and will transition to `terminated` state.

      - `BetaManagedAgentsModelRateLimitedErrorObject object`

        The model request was rate-limited.

        - `type: "model_rate_limited_error"`

        - `message: string`

          Human-readable error description.

        - `retry_status: BetaManagedAgentsRetryStatusRetrying or BetaManagedAgentsRetryStatusExhausted or BetaManagedAgentsRetryStatusTerminal`

          What the client should do next.

          - `BetaManagedAgentsRetryStatusRetrying object`

            The server is retrying automatically. Client should wait; the same error type may fire again as retrying, then once as exhausted when the retry budget runs out.

          - `BetaManagedAgentsRetryStatusExhausted object`

            This turn is dead and the session returns to idle. Client may send a new prompt. User messages that the agent has not yet read stay queued for a later turn. If the session has `async_tools` enabled, it can stay `running` with no time limit. The client can send a new prompt before it goes idle, which can end open tool calls. It can also go idle with `requires_action` if a tool call still waits on the client.

          - `BetaManagedAgentsRetryStatusTerminal object`

            The session encountered a terminal error and will transition to `terminated` state.

      - `BetaManagedAgentsModelRequestFailedErrorObject object`

        A model request failed for a reason other than overload or rate-limiting.

        - `type: "model_request_failed_error"`

        - `message: string`

          Human-readable error description.

        - `retry_status: BetaManagedAgentsRetryStatusRetrying or BetaManagedAgentsRetryStatusExhausted or BetaManagedAgentsRetryStatusTerminal`

          What the client should do next.

          - `BetaManagedAgentsRetryStatusRetrying object`

            The server is retrying automatically. Client should wait; the same error type may fire again as retrying, then once as exhausted when the retry budget runs out.

          - `BetaManagedAgentsRetryStatusExhausted object`

            This turn is dead and the session returns to idle. Client may send a new prompt. User messages that the agent has not yet read stay queued for a later turn. If the session has `async_tools` enabled, it can stay `running` with no time limit. The client can send a new prompt before it goes idle, which can end open tool calls. It can also go idle with `requires_action` if a tool call still waits on the client.

          - `BetaManagedAgentsRetryStatusTerminal object`

            The session encountered a terminal error and will transition to `terminated` state.

      - `BetaManagedAgentsMCPConnectionFailedErrorObject object`

        Failed to connect to an MCP server.

        - `type: "mcp_connection_failed_error"`

        - `mcp_server_name: string`

          Name of the MCP server that failed to connect.

        - `message: string`

          Human-readable error description.

        - `retry_status: BetaManagedAgentsRetryStatusRetrying or BetaManagedAgentsRetryStatusExhausted or BetaManagedAgentsRetryStatusTerminal`

          What the client should do next.

          - `BetaManagedAgentsRetryStatusRetrying object`

            The server is retrying automatically. Client should wait; the same error type may fire again as retrying, then once as exhausted when the retry budget runs out.

          - `BetaManagedAgentsRetryStatusExhausted object`

            This turn is dead and the session returns to idle. Client may send a new prompt. User messages that the agent has not yet read stay queued for a later turn. If the session has `async_tools` enabled, it can stay `running` with no time limit. The client can send a new prompt before it goes idle, which can end open tool calls. It can also go idle with `requires_action` if a tool call still waits on the client.

          - `BetaManagedAgentsRetryStatusTerminal object`

            The session encountered a terminal error and will transition to `terminated` state.

      - `BetaManagedAgentsMCPAuthenticationFailedErrorObject object`

        Authentication to an MCP server failed.

        - `type: "mcp_authentication_failed_error"`

        - `mcp_server_name: string`

          Name of the MCP server that failed authentication.

        - `message: string`

          Human-readable error description.

        - `retry_status: BetaManagedAgentsRetryStatusRetrying or BetaManagedAgentsRetryStatusExhausted or BetaManagedAgentsRetryStatusTerminal`

          What the client should do next.

          - `BetaManagedAgentsRetryStatusRetrying object`

            The server is retrying automatically. Client should wait; the same error type may fire again as retrying, then once as exhausted when the retry budget runs out.

          - `BetaManagedAgentsRetryStatusExhausted object`

            This turn is dead and the session returns to idle. Client may send a new prompt. User messages that the agent has not yet read stay queued for a later turn. If the session has `async_tools` enabled, it can stay `running` with no time limit. The client can send a new prompt before it goes idle, which can end open tool calls. It can also go idle with `requires_action` if a tool call still waits on the client.

          - `BetaManagedAgentsRetryStatusTerminal object`

            The session encountered a terminal error and will transition to `terminated` state.

      - `BetaManagedAgentsToolUseLimitReachedErrorObject object`

        The turn stopped at one of two limits on tool use, not because a request failed. One limit is on tool-use rounds (one model response that calls tools, plus running those tools, is one round). The other is on model responses in a row that each request a single tool call and are cut off by the model's output or context limit before the call is complete. None of those calls runs. `message` states the limit that applied. The thread goes idle with `stop_reason: retries_exhausted` (a child thread then terminates); the next `user.message` starts a new turn. If the session has `async_tools` enabled, the thread can stay `running` first. It can also go idle with `requires_action`, without terminating, if a tool call still waits on the client.

        - `type: "tool_use_limit_reached_error"`

        - `message: string`

          Human-readable error description.

        - `retry_status: BetaManagedAgentsRetryStatusRetrying or BetaManagedAgentsRetryStatusExhausted or BetaManagedAgentsRetryStatusTerminal`

          What the client should do next.

          - `BetaManagedAgentsRetryStatusRetrying object`

            The server is retrying automatically. Client should wait; the same error type may fire again as retrying, then once as exhausted when the retry budget runs out.

          - `BetaManagedAgentsRetryStatusExhausted object`

            This turn is dead and the session returns to idle. Client may send a new prompt. User messages that the agent has not yet read stay queued for a later turn. If the session has `async_tools` enabled, it can stay `running` with no time limit. The client can send a new prompt before it goes idle, which can end open tool calls. It can also go idle with `requires_action` if a tool call still waits on the client.

          - `BetaManagedAgentsRetryStatusTerminal object`

            The session encountered a terminal error and will transition to `terminated` state.

      - `BetaManagedAgentsCompactionLimitReachedErrorObject object`

        The turn stopped because the context was compacted the maximum number of times in a row without the model producing a message or a tool call, not because a request failed. The thread goes idle with `stop_reason: retries_exhausted` (a child thread then terminates); the next `user.message` starts a new turn. If the session has `async_tools` enabled, the thread can stay `running` first. It can also go idle with `requires_action`, without terminating, if a tool call still waits on the client.

        - `type: "compaction_limit_reached_error"`

        - `message: string`

          Human-readable error description.

        - `retry_status: BetaManagedAgentsRetryStatusRetrying or BetaManagedAgentsRetryStatusExhausted or BetaManagedAgentsRetryStatusTerminal`

          What the client should do next.

          - `BetaManagedAgentsRetryStatusRetrying object`

            The server is retrying automatically. Client should wait; the same error type may fire again as retrying, then once as exhausted when the retry budget runs out.

          - `BetaManagedAgentsRetryStatusExhausted object`

            This turn is dead and the session returns to idle. Client may send a new prompt. User messages that the agent has not yet read stay queued for a later turn. If the session has `async_tools` enabled, it can stay `running` with no time limit. The client can send a new prompt before it goes idle, which can end open tool calls. It can also go idle with `requires_action` if a tool call still waits on the client.

          - `BetaManagedAgentsRetryStatusTerminal object`

            The session encountered a terminal error and will transition to `terminated` state.

      - `BetaManagedAgentsS3AccessDeniedErrorObject object`

        S3 refused the sandbox's execution role, or the bucket does not belong to the account that created the session. No tool runs in the sandbox until it starts successfully.

        - `type: "s3_access_denied_error"`

        - `message: string`

          Human-readable error description.

        - `path: string or null`

          The `mount_path` of the entry that failed. Null when it could not be identified.

        - `retry_status: BetaManagedAgentsRetryStatusRetrying or BetaManagedAgentsRetryStatusExhausted or BetaManagedAgentsRetryStatusTerminal`

          What the client should do next. Always `exhausted`. Fix the cause before trying again. This error can end a running turn with the stop reason `retries_exhausted`. To retry, send a new message, which tries the mounts and copies again. Messages the session already accepted are kept, so do not send them again. If the session is already idle, it keeps its stop reason, and no `session.status_idle` event follows.

          - `BetaManagedAgentsRetryStatusRetrying object`

            The server is retrying automatically. Client should wait; the same error type may fire again as retrying, then once as exhausted when the retry budget runs out.

          - `BetaManagedAgentsRetryStatusExhausted object`

            This turn is dead and the session returns to idle. Client may send a new prompt. User messages that the agent has not yet read stay queued for a later turn. If the session has `async_tools` enabled, it can stay `running` with no time limit. The client can send a new prompt before it goes idle, which can end open tool calls. It can also go idle with `requires_action` if a tool call still waits on the client.

          - `BetaManagedAgentsRetryStatusTerminal object`

            The session encountered a terminal error and will transition to `terminated` state.

      - `BetaManagedAgentsS3NotFoundErrorObject object`

        The bucket of a mount, or the object of a copy, does not exist. No tool runs in the sandbox until it starts successfully.

        - `type: "s3_not_found_error"`

        - `message: string`

          Human-readable error description.

        - `path: string or null`

          The `mount_path` of the entry that failed. Null when it could not be identified.

        - `retry_status: BetaManagedAgentsRetryStatusRetrying or BetaManagedAgentsRetryStatusExhausted or BetaManagedAgentsRetryStatusTerminal`

          What the client should do next. Always `exhausted`. Fix the cause before trying again. This error can end a running turn with the stop reason `retries_exhausted`. To retry, send a new message, which tries the mounts and copies again. Messages the session already accepted are kept, so do not send them again. If the session is already idle, it keeps its stop reason, and no `session.status_idle` event follows.

          - `BetaManagedAgentsRetryStatusRetrying object`

            The server is retrying automatically. Client should wait; the same error type may fire again as retrying, then once as exhausted when the retry budget runs out.

          - `BetaManagedAgentsRetryStatusExhausted object`

            This turn is dead and the session returns to idle. Client may send a new prompt. User messages that the agent has not yet read stay queued for a later turn. If the session has `async_tools` enabled, it can stay `running` with no time limit. The client can send a new prompt before it goes idle, which can end open tool calls. It can also go idle with `requires_action` if a tool call still waits on the client.

          - `BetaManagedAgentsRetryStatusTerminal object`

            The session encountered a terminal error and will transition to `terminated` state.

      - `BetaManagedAgentsS3MountErrorObject object`

        A mount failed, and no more specific error type describes the cause. It can also be sent, with a null `path`, when the sandbox is not ready in time. No tool runs in the sandbox until it starts successfully.

        - `type: "s3_mount_error"`

        - `message: string`

          Human-readable error description.

        - `path: string or null`

          The `mount_path` of the entry that failed. Null when it could not be identified.

        - `retry_status: BetaManagedAgentsRetryStatusRetrying or BetaManagedAgentsRetryStatusExhausted or BetaManagedAgentsRetryStatusTerminal`

          What the client should do next. Always `exhausted`. Fix the cause, if there is one, before trying again. This error can end a running turn with the stop reason `retries_exhausted`. To retry, send a new message, which tries the mounts and copies again. Messages the session already accepted are kept, so do not send them again. If the session is already idle, it keeps its stop reason, and no `session.status_idle` event follows. If the sandbox stopped while a tool call was running and the retry fails too, create a new session.

          - `BetaManagedAgentsRetryStatusRetrying object`

            The server is retrying automatically. Client should wait; the same error type may fire again as retrying, then once as exhausted when the retry budget runs out.

          - `BetaManagedAgentsRetryStatusExhausted object`

            This turn is dead and the session returns to idle. Client may send a new prompt. User messages that the agent has not yet read stay queued for a later turn. If the session has `async_tools` enabled, it can stay `running` with no time limit. The client can send a new prompt before it goes idle, which can end open tool calls. It can also go idle with `requires_action` if a tool call still waits on the client.

          - `BetaManagedAgentsRetryStatusTerminal object`

            The session encountered a terminal error and will transition to `terminated` state.

      - `BetaManagedAgentsS3CopyErrorObject object`

        A copy failed, and no more specific error type describes the cause. An object over the `s3_object` size limits is one such cause. No tool runs in the sandbox until it starts successfully.

        - `type: "s3_copy_error"`

        - `message: string`

          Human-readable error description.

        - `path: string or null`

          The `mount_path` of the entry that failed. Null when it could not be identified.

        - `retry_status: BetaManagedAgentsRetryStatusRetrying or BetaManagedAgentsRetryStatusExhausted or BetaManagedAgentsRetryStatusTerminal`

          What the client should do next. Always `exhausted`. Fix the cause before trying again. This error can end a running turn with the stop reason `retries_exhausted`. To retry, send a new message, which tries the mounts and copies again. Messages the session already accepted are kept, so do not send them again. If the session is already idle, it keeps its stop reason, and no `session.status_idle` event follows.

          - `BetaManagedAgentsRetryStatusRetrying object`

            The server is retrying automatically. Client should wait; the same error type may fire again as retrying, then once as exhausted when the retry budget runs out.

          - `BetaManagedAgentsRetryStatusExhausted object`

            This turn is dead and the session returns to idle. Client may send a new prompt. User messages that the agent has not yet read stay queued for a later turn. If the session has `async_tools` enabled, it can stay `running` with no time limit. The client can send a new prompt before it goes idle, which can end open tool calls. It can also go idle with `requires_action` if a tool call still waits on the client.

          - `BetaManagedAgentsRetryStatusTerminal object`

            The session encountered a terminal error and will transition to `terminated` state.

      - `BetaManagedAgentsMountPathConflictErrorObject object`

        The `mount_path` of an `s3_mount` or `s3_object` is at, above, or under a mount the sandbox already holds. An `s3_object` under storage kept for this session alone, such as AgentCore session storage, is not a conflict. A retry cannot clear the conflict: create a new session with another path, or change the sandbox.

        - `type: "mount_path_conflict_error"`

        - `message: string`

          Human-readable error description.

        - `path: string or null`

          The `mount_path` of the entry that failed. Null when it could not be identified.

        - `retry_status: BetaManagedAgentsRetryStatusRetrying or BetaManagedAgentsRetryStatusExhausted or BetaManagedAgentsRetryStatusTerminal`

          What the client should do next. Always `exhausted`. Create a new session with another path, or change the sandbox. This error can end a running turn with the stop reason `retries_exhausted`. If the session is already idle, it keeps its stop reason, and no `session.status_idle` event follows.

          - `BetaManagedAgentsRetryStatusRetrying object`

            The server is retrying automatically. Client should wait; the same error type may fire again as retrying, then once as exhausted when the retry budget runs out.

          - `BetaManagedAgentsRetryStatusExhausted object`

            This turn is dead and the session returns to idle. Client may send a new prompt. User messages that the agent has not yet read stay queued for a later turn. If the session has `async_tools` enabled, it can stay `running` with no time limit. The client can send a new prompt before it goes idle, which can end open tool calls. It can also go idle with `requires_action` if a tool call still waits on the client.

          - `BetaManagedAgentsRetryStatusTerminal object`

            The session encountered a terminal error and will transition to `terminated` state.

      - `BetaManagedAgentsWorkingDirectoryErrorObject object`

        `working_directory` does not exist, and the user the session's tools run as may not create it. A retry cannot clear it: create a new session with another path, or change the sandbox.

        - `type: "working_directory_error"`

        - `message: string`

          Human-readable error description.

        - `path: string or null`

          The session's `working_directory`. Null when it could not be identified.

        - `retry_status: BetaManagedAgentsRetryStatusRetrying or BetaManagedAgentsRetryStatusExhausted or BetaManagedAgentsRetryStatusTerminal`

          What the client should do next. Always `exhausted`. Create a new session with another path, or change the sandbox. This error can end a running turn with the stop reason `retries_exhausted`. If the session is already idle, it keeps its stop reason, and no `session.status_idle` event follows.

          - `BetaManagedAgentsRetryStatusRetrying object`

            The server is retrying automatically. Client should wait; the same error type may fire again as retrying, then once as exhausted when the retry budget runs out.

          - `BetaManagedAgentsRetryStatusExhausted object`

            This turn is dead and the session returns to idle. Client may send a new prompt. User messages that the agent has not yet read stay queued for a later turn. If the session has `async_tools` enabled, it can stay `running` with no time limit. The client can send a new prompt before it goes idle, which can end open tool calls. It can also go idle with `requires_action` if a tool call still waits on the client.

          - `BetaManagedAgentsRetryStatusTerminal object`

            The session encountered a terminal error and will transition to `terminated` state.

    - `processed_at: string`

      Timestamp when the error occurred.

      format: date-time

  - `BetaManagedAgentsSessionStatusRescheduledEvent object`

    Indicates the session is recovering from an error state and is rescheduled for execution.

    - `type: "session.status_rescheduled"`

    - `id: string`

      Unique identifier for this event.

    - `processed_at: string`

      Timestamp of status change.

      format: date-time

  - `BetaManagedAgentsSessionStatusRunningEvent object`

    Indicates the session is actively running and the agent is working.

    - `type: "session.status_running"`

    - `id: string`

      Unique identifier for this event.

    - `processed_at: string`

      Timestamp of status change.

      format: date-time

  - `BetaManagedAgentsSessionStatusIdleEvent object`

    Indicates the agent has paused and is awaiting user input.

    - `type: "session.status_idle"`

    - `id: string`

      Unique identifier for this event.

    - `processed_at: string`

      Timestamp of status change.

      format: date-time

    - `stop_details: BetaManagedAgentsSessionRefusalStopDetails or null`

      Structured information about why the session stopped. `null` when there is nothing more to report.

      - `type: "refusal"`

      - `category: "cyber" or "bio" or "frontier_llm" or 3 more or null`

        The policy category that triggered the refusal, or `null` when there is no named category. New values can be added over time.

        - `"cyber"`

        - `"bio"`

        - `"frontier_llm"`

        - `"reasoning_extraction"`

        - `"general_harms"`

        - `"cryptanalysis"`

      - `explanation: string or null`

        Human-readable explanation of the refusal, or `null` when none is available. The wording can change, so do not parse it.

    - `stop_reason: BetaManagedAgentsSessionEndTurn or BetaManagedAgentsSessionRequiresAction or BetaManagedAgentsSessionRetriesExhausted or 2 more`

      - `BetaManagedAgentsSessionEndTurn object`

        The agent completed its turn naturally and is ready for the next user message.

        - `type: "end_turn"`

      - `BetaManagedAgentsSessionRequiresAction object`

        The agent is idle waiting on one or more blocking user-input events (tool confirmation, custom tool result, etc.). Resolving all of them transitions the session back to running. If the session has `async_tools` enabled, it can also go back to running after some of them are resolved, after an accepted `user.message`, or with no input from the client.

        - `type: "requires_action"`

        - `event_ids: array of string`

          The ids of events the agent is blocked on. Resolving fewer than all re-emits `session.status_idle` with the remainder. If the session has `async_tools` enabled, it can go to `running` first, and the next idle event can list other ids. Several idle events can list the same id, so execute each call only once.

      - `BetaManagedAgentsSessionRetriesExhausted object`

        The turn ended because repeated errors exhausted the retry budget or an error escalated to `retry_status: 'exhausted'`.

        - `type: "retries_exhausted"`

      - `BetaManagedAgentsSessionBudgetReached object`

        The agent stopped because the session's tracked list cost reached its budget, or because its usage includes a model with no list price (which the budget cannot measure). Raise the budget to continue — or, if raising is rejected because a model has no list price, remove the budget.

        - `type: "budget_reached"`

      - `BetaManagedAgentsSessionRefusal object`

        The turn ended because the model's response was refused, for example by a safety classifier.

        - `type: "refusal"`

  - `BetaManagedAgentsSessionStatusTerminatedEvent object`

    Indicates the session has terminated, either due to an error or completion.

    - `type: "session.status_terminated"`

    - `id: string`

      Unique identifier for this event.

    - `processed_at: string`

      Timestamp of status change.

      format: date-time

  - `BetaManagedAgentsSessionThreadCreatedEvent object`

    Emitted when a child thread is created. Written to the parent thread's output stream so clients observing the session see child creation.

    - `type: "session.thread_created"`

    - `id: string`

      Unique identifier for this event.

    - `agent_name: string`

      Name of the callable agent the thread runs.

    - `processed_at: string`

      Timestamp when the thread was created.

      format: date-time

    - `session_thread_id: string`

      Public `sthr_` ID of the newly created thread.

    - `workflow_run_id: string or null`

      Identifier of the workflow run that created the thread, or `null` for any other thread.

  - `BetaManagedAgentsSessionThreadStatusRunningEvent object`

    A session thread has begun executing. Emitted on the thread's own stream and cross-posted to the primary stream for child threads.

    - `type: "session.thread_status_running"`

    - `id: string`

      Unique identifier for this event.

    - `agent_name: string`

      Name of the agent the thread runs.

    - `processed_at: string`

      Timestamp of the status transition.

      format: date-time

    - `session_thread_id: string`

      Public sthr_ ID of the thread that started running.

  - `BetaManagedAgentsSessionThreadStatusIdleEvent object`

    A session thread has yielded and is awaiting input. Emitted on the thread's own stream and cross-posted to the primary stream for child threads.

    - `type: "session.thread_status_idle"`

    - `id: string`

      Unique identifier for this event.

    - `agent_name: string`

      Name of the agent the thread runs.

    - `processed_at: string`

      Timestamp of the status transition.

      format: date-time

    - `session_thread_id: string`

      Public sthr_ ID of the thread that went idle.

    - `stop_details: BetaManagedAgentsSessionRefusalStopDetails or null`

      Structured information about why the thread stopped. `null` when there is nothing more to report.

    - `stop_reason: BetaManagedAgentsSessionEndTurn or BetaManagedAgentsSessionRequiresAction or BetaManagedAgentsSessionRetriesExhausted or 2 more`

      - `BetaManagedAgentsSessionEndTurn object`

        The agent completed its turn naturally and is ready for the next user message.

      - `BetaManagedAgentsSessionRequiresAction object`

        The agent is idle waiting on one or more blocking user-input events (tool confirmation, custom tool result, etc.). Resolving all of them transitions the session back to running. If the session has `async_tools` enabled, it can also go back to running after some of them are resolved, after an accepted `user.message`, or with no input from the client.

      - `BetaManagedAgentsSessionRetriesExhausted object`

        The turn ended because repeated errors exhausted the retry budget or an error escalated to `retry_status: 'exhausted'`.

      - `BetaManagedAgentsSessionBudgetReached object`

        The agent stopped because the session's tracked list cost reached its budget, or because its usage includes a model with no list price (which the budget cannot measure). Raise the budget to continue — or, if raising is rejected because a model has no list price, remove the budget.

      - `BetaManagedAgentsSessionRefusal object`

        The turn ended because the model's response was refused, for example by a safety classifier.

  - `BetaManagedAgentsSessionThreadStatusTerminatedEvent object`

    A session thread has terminated and will accept no further input. Emitted on the thread's own stream and cross-posted to the primary stream for child threads.

    - `type: "session.thread_status_terminated"`

    - `id: string`

      Unique identifier for this event.

    - `agent_name: string`

      Name of the agent the thread runs.

    - `processed_at: string`

      Timestamp of the status transition.

      format: date-time

    - `session_thread_id: string`

      Public sthr_ ID of the thread that terminated.

  - `BetaManagedAgentsSessionThreadStatusRescheduledEvent object`

    A session thread hit a transient error and is retrying automatically. Emitted on the thread's own stream and cross-posted to the primary stream for child threads.

    - `type: "session.thread_status_rescheduled"`

    - `id: string`

      Unique identifier for this event.

    - `agent_name: string`

      Name of the agent the thread runs.

    - `processed_at: string`

      Timestamp of the status transition.

      format: date-time

    - `session_thread_id: string`

      Public sthr_ ID of the thread that is retrying.

  - `BetaManagedAgentsBedrockSessionUpdatedEvent object`

    Emitted when a session update changed at least one field. The new configuration applies from the next turn.

    - `type: "session.updated"`

    - `id: string`

      Unique identifier for this event.

      pattern: ^sevt_(local_)?01[1-9A-HJ-NP-Za-km-z]{22}$

    - `processed_at: string`

      Timestamp when the update was applied.

      format: date-time

    - `sent_by: BetaManagedAgentsCallerIdentity or null`

      The caller that made the update. Null when none was recorded.

    - `agent: optional BetaManagedAgentsBedrockSessionAgent`

      The session's effective agent configuration after the update. Present only when the update changed `agent` (tools or mcp_servers); when present it is the full materialised snapshot, not a diff.

      - `type: "agent"`

      - `id: string`

        Unique identifier of the agent.

      - `description: string or null`

        Description of what the agent does. Null if unset.

      - `mcp_servers: array of BetaManagedAgentsGatewayMCPServer`

        MCP servers the agent connects to.

        - `BetaManagedAgentsAWSAgentCoreGatewayMCPServer object`

          MCP server connection through an Amazon Bedrock AgentCore gateway as returned in API responses.

          - `type: "aws_agentcore_gateway"`

          - `gateway_arn: string`

            ARN of the gateway.

          - `name: string`

            Unique name of this server, referenced by mcp_toolset configurations.

      - `model: BetaManagedAgentsModelConfig`

        Model the agent uses.

        - `id: BetaManagedAgentsModel`

          The model that will power your agent.

          See [models](https://docs.anthropic.com/en/docs/models-overview) for additional details and options.

          - `"claude-opus-5-6"`

            Powerful intelligence for coding, knowledge work, and long-running agents

          - `"claude-sonnet-5-6"`

            Efficient model for coding and agents

          - `"claude-fable-5-2"`

            Built for the most ambitious work in coding, enterprise workflows, and the sciences

          - `"claude-haiku-5-5"`

            Fastest model for high-volume, real-time tasks

          - `"claude-sonnet-5-5"`

            Efficient model for coding and agents

          - `"claude-opus-5-5"`

            Powerful intelligence for coding, knowledge work, and long-running agents

          - `"claude-fable-5-1"`

            Frontier intelligence for ambitious tasks across coding, scientific discovery, and enterprise workflows

          - `"claude-sonnet-5"`

            Efficient model for coding and agents

          - `"claude-fable-5"`

            Next generation of intelligence for the hardest knowledge work and coding problems

          - `"claude-opus-5"`

            Powerful intelligence for long-running agents and coding

          - `"claude-opus-4-8"`

            Powerful intelligence for long-running agents and coding

          - `"claude-opus-4-7"`

            Powerful intelligence for long-running agents and coding

          - `"claude-opus-4-6"`

            Powerful intelligence for long-running agents and coding

          - `"claude-sonnet-4-6"`

            Best combination of speed and intelligence

          - `"claude-haiku-4-5"`

          - `"claude-haiku-4-5-20251001"`

          - `"claude-opus-4-5"`

            **Deprecated**: Will reach end-of-life on January 22, 2027. Please migrate to claude-opus-5-5. Visit https://docs.anthropic.com/en/docs/resources/model-deprecations for more information.

            Powerful intelligence for long-running agents and coding

          - `"claude-opus-4-5-20251101"`

            **Deprecated**: Will reach end-of-life on January 22, 2027. Please migrate to claude-opus-5-5. Visit https://docs.anthropic.com/en/docs/resources/model-deprecations for more information.

            Powerful intelligence for long-running agents and coding

          - `string`

        - `effort: optional BetaManagedAgentsEffortLow or BetaManagedAgentsEffortMedium or BetaManagedAgentsEffortHigh or 2 more`

          How hard Claude works on each inference call. One of `low`, `medium`, `high`, `xhigh`, `max`. Always present; resolved to the per-model default at save time when not supplied.

          - `BetaManagedAgentsEffortLow object`

            Low effort. Favors latency over reasoning depth.

            - `type: "low"`

          - `BetaManagedAgentsEffortMedium object`

            Medium effort. Balances latency and reasoning depth.

            - `type: "medium"`

          - `BetaManagedAgentsEffortHigh object`

            High effort. Favors reasoning depth.

            - `type: "high"`

          - `BetaManagedAgentsEffortXHigh object`

            Extra-high effort. Not all models accept this level.

            - `type: "xhigh"`

          - `BetaManagedAgentsEffortMax object`

            Maximum effort. Favors reasoning depth over latency.

            - `type: "max"`

        - `inference_geo: optional string`

          Geographic region for model inference. When unset, requests fall through to the workspace's default_inference_geo.

        - `speed: optional "standard" or "fast"`

          Inference speed mode. `fast` provides significantly faster output token generation at premium pricing. Defaults to `standard`. Not all models support `fast`; invalid combinations are rejected at create time.

          - `"standard"`

          - `"fast"`

      - `multiagent: BetaManagedAgentsBedrockSessionMultiagent or null`

        Resolved multiagent orchestration configuration. Null when the agent is single-threaded.

        - `BetaManagedAgentsBedrockSessionMultiagentCoordinator object`

          Resolved coordinator topology with full agent definitions for each roster member.

          - `type: "coordinator"`

          - `agents: array of BetaManagedAgentsBedrockSessionRosterEntry`

            Full `agent` definitions the coordinator may spawn as session threads.

            - `BetaManagedAgentsBedrockSessionThreadAgent object`

              Resolved `agent` definition for a single `session_thread` on Amazon Bedrock. Snapshot of the agent at thread creation time. The multiagent roster is not repeated here; read it from the session's `agent`.

              - `type: "agent"`

              - `id: string`

                Unique identifier of the agent.

              - `description: string or null`

                Description of what the agent does. Null if unset.

              - `mcp_servers: array of BetaManagedAgentsGatewayMCPServer`

                MCP servers the agent connects to.

                - `BetaManagedAgentsAWSAgentCoreGatewayMCPServer object`

                  MCP server connection through an Amazon Bedrock AgentCore gateway as returned in API responses.

              - `model: BetaManagedAgentsModelConfig`

                Model the agent uses.

              - `name: string`

                Human-readable name of the agent.

              - `skills: array of BetaManagedAgentsSandboxSkill`

                Folders of skills available to the agent, with `{session_id}` filled in.

                - `BetaManagedAgentsSandboxPathSkill object`

                  A folder in the session's sandbox that contains skills, as returned in API responses.

                  - `type: "sandbox_path"`

                  - `path: string`

                    Absolute path of the folder.

                - `BetaManagedAgentsS3MountSkill object`

                  An S3 folder that contains skills, as returned in API responses.

                  - `type: "s3_mount"`

                  - `mount_path: string`

                    Where the folder is mounted in the sandbox.

                  - `region: string`

                    AWS Region of the bucket.

                  - `s3_uri: string`

                    The S3 folder, with exactly one trailing `/`. `{session_id}` is returned as written.

              - `system: string or null`

                System prompt. Null if unset.

              - `tools: array of BetaManagedAgentsBedrockAgentTool`

                Tool configurations available to the agent.

                - `BetaManagedAgentsAgentToolset20260401 object`

                  - `type: "agent_toolset_20260401"`

                  - `configs: array of BetaManagedAgentsAgentToolConfig`

                    - `BetaManagedAgentsBashToolConfig object`

                      Configuration for the bash tool.

                      - `type: "bash"`

                      - `enabled: boolean`

                      - `name: "bash"`

                      - `permission_policy: BetaManagedAgentsAlwaysAllowPolicy or BetaManagedAgentsAlwaysAskPolicy or BetaManagedAgentsAutoPolicy`

                        Permission policy for tool execution.

                        - `BetaManagedAgentsAlwaysAllowPolicy object`

                          Tool calls are automatically approved without user confirmation.

                          - `type: "always_allow"`

                        - `BetaManagedAgentsAlwaysAskPolicy object`

                          Tool calls require user confirmation before execution.

                          - `type: "always_ask"`

                        - `BetaManagedAgentsAutoPolicy object`

                          The server decides each tool call individually: it judges, from the tool, its input, and the session content so far, whether the call is safe to execute or high-risk, and evaluates it to allow when judged safe and to deny when judged high-risk. A call the server cannot reach a judgement on evaluates to ask, or for some causes to deny, for example when the organization is out of credits or has reached a spend limit.

                          - `type: "auto"`

                    - `BetaManagedAgentsEditToolConfig object`

                      Configuration for the edit tool.

                      - `type: "edit"`

                      - `enabled: boolean`

                      - `name: "edit"`

                      - `permission_policy: BetaManagedAgentsAlwaysAllowPolicy or BetaManagedAgentsAlwaysAskPolicy or BetaManagedAgentsAutoPolicy`

                        Permission policy for tool execution.

                        - `BetaManagedAgentsAlwaysAllowPolicy object`

                          Tool calls are automatically approved without user confirmation.

                        - `BetaManagedAgentsAlwaysAskPolicy object`

                          Tool calls require user confirmation before execution.

                        - `BetaManagedAgentsAutoPolicy object`

                          The server decides each tool call individually: it judges, from the tool, its input, and the session content so far, whether the call is safe to execute or high-risk, and evaluates it to allow when judged safe and to deny when judged high-risk. A call the server cannot reach a judgement on evaluates to ask, or for some causes to deny, for example when the organization is out of credits or has reached a spend limit.

                    - `BetaManagedAgentsReadToolConfig object`

                      Configuration for the read tool.

                      - `type: "read"`

                      - `enabled: boolean`

                      - `name: "read"`

                      - `permission_policy: BetaManagedAgentsAlwaysAllowPolicy or BetaManagedAgentsAlwaysAskPolicy or BetaManagedAgentsAutoPolicy`

                        Permission policy for tool execution.

                        - `BetaManagedAgentsAlwaysAllowPolicy object`

                          Tool calls are automatically approved without user confirmation.

                        - `BetaManagedAgentsAlwaysAskPolicy object`

                          Tool calls require user confirmation before execution.

                        - `BetaManagedAgentsAutoPolicy object`

                          The server decides each tool call individually: it judges, from the tool, its input, and the session content so far, whether the call is safe to execute or high-risk, and evaluates it to allow when judged safe and to deny when judged high-risk. A call the server cannot reach a judgement on evaluates to ask, or for some causes to deny, for example when the organization is out of credits or has reached a spend limit.

                    - `BetaManagedAgentsWriteToolConfig object`

                      Configuration for the write tool.

                      - `type: "write"`

                      - `enabled: boolean`

                      - `name: "write"`

                      - `permission_policy: BetaManagedAgentsAlwaysAllowPolicy or BetaManagedAgentsAlwaysAskPolicy or BetaManagedAgentsAutoPolicy`

                        Permission policy for tool execution.

                        - `BetaManagedAgentsAlwaysAllowPolicy object`

                          Tool calls are automatically approved without user confirmation.

                        - `BetaManagedAgentsAlwaysAskPolicy object`

                          Tool calls require user confirmation before execution.

                        - `BetaManagedAgentsAutoPolicy object`

                          The server decides each tool call individually: it judges, from the tool, its input, and the session content so far, whether the call is safe to execute or high-risk, and evaluates it to allow when judged safe and to deny when judged high-risk. A call the server cannot reach a judgement on evaluates to ask, or for some causes to deny, for example when the organization is out of credits or has reached a spend limit.

                    - `BetaManagedAgentsGlobToolConfig object`

                      Configuration for the glob tool.

                      - `type: "glob"`

                      - `enabled: boolean`

                      - `name: "glob"`

                      - `permission_policy: BetaManagedAgentsAlwaysAllowPolicy or BetaManagedAgentsAlwaysAskPolicy or BetaManagedAgentsAutoPolicy`

                        Permission policy for tool execution.

                        - `BetaManagedAgentsAlwaysAllowPolicy object`

                          Tool calls are automatically approved without user confirmation.

                        - `BetaManagedAgentsAlwaysAskPolicy object`

                          Tool calls require user confirmation before execution.

                        - `BetaManagedAgentsAutoPolicy object`

                          The server decides each tool call individually: it judges, from the tool, its input, and the session content so far, whether the call is safe to execute or high-risk, and evaluates it to allow when judged safe and to deny when judged high-risk. A call the server cannot reach a judgement on evaluates to ask, or for some causes to deny, for example when the organization is out of credits or has reached a spend limit.

                    - `BetaManagedAgentsGrepToolConfig object`

                      Configuration for the grep tool.

                      - `type: "grep"`

                      - `enabled: boolean`

                      - `name: "grep"`

                      - `permission_policy: BetaManagedAgentsAlwaysAllowPolicy or BetaManagedAgentsAlwaysAskPolicy or BetaManagedAgentsAutoPolicy`

                        Permission policy for tool execution.

                        - `BetaManagedAgentsAlwaysAllowPolicy object`

                          Tool calls are automatically approved without user confirmation.

                        - `BetaManagedAgentsAlwaysAskPolicy object`

                          Tool calls require user confirmation before execution.

                        - `BetaManagedAgentsAutoPolicy object`

                          The server decides each tool call individually: it judges, from the tool, its input, and the session content so far, whether the call is safe to execute or high-risk, and evaluates it to allow when judged safe and to deny when judged high-risk. A call the server cannot reach a judgement on evaluates to ask, or for some causes to deny, for example when the organization is out of credits or has reached a spend limit.

                    - `BetaManagedAgentsWebFetchToolConfig object`

                      Configuration for the web_fetch tool.

                      - `type: "web_fetch"`

                      - `enabled: boolean`

                      - `name: "web_fetch"`

                      - `permission_policy: BetaManagedAgentsAlwaysAllowPolicy or BetaManagedAgentsAlwaysAskPolicy or BetaManagedAgentsAutoPolicy`

                        Permission policy for tool execution.

                        - `BetaManagedAgentsAlwaysAllowPolicy object`

                          Tool calls are automatically approved without user confirmation.

                        - `BetaManagedAgentsAlwaysAskPolicy object`

                          Tool calls require user confirmation before execution.

                        - `BetaManagedAgentsAutoPolicy object`

                          The server decides each tool call individually: it judges, from the tool, its input, and the session content so far, whether the call is safe to execute or high-risk, and evaluates it to allow when judged safe and to deny when judged high-risk. A call the server cannot reach a judgement on evaluates to ask, or for some causes to deny, for example when the organization is out of credits or has reached a spend limit.

                      - `url_sources: BetaManagedAgentsWebFetchURLSources or null`

                        Which sources contribute URLs the tool may fetch, always in the object form. Null when not set, which allows every source.

                        - `client_tool_results: BetaManagedAgentsWebFetchURLSourceToolFilter or null`

                          Which custom tools' results contribute URLs that may be fetched. Null when not set, which allows every custom tool's results.

                          - `BetaManagedAgentsWebFetchURLSourceAll object`

                            Every URL from this source may be fetched. This is the default.

                            - `type: "all"`

                          - `BetaManagedAgentsWebFetchURLSourceNone object`

                            This source contributes no URLs that may be fetched.

                            - `type: "none"`

                          - `BetaManagedAgentsWebFetchURLSourceOnly object`

                            Only the named tools' results contribute URLs that may be fetched.

                            - `type: "only"`

                            - `tools: array of BetaManagedAgentsWebFetchURLSourceToolReference`

                              The tools whose results contribute. Between 1 and 128 entries, each with a different name. An empty list is rejected; use "none" to allow no tool's results.

                              - `type: "tool_reference"`

                                Must be "tool_reference".

                              - `name: string`

                                Name of the tool. Compared exactly, so upper and lower case letters are different.

                                minLength: 1, maxLength: 128

                          - `BetaManagedAgentsWebFetchURLSourceExcept object`

                            Every tool's results contribute URLs that may be fetched, except the named tools' results.

                            - `type: "except"`

                            - `tools: array of BetaManagedAgentsWebFetchURLSourceToolReference`

                              The tools whose results do not contribute. Between 1 and 128 entries, each with a different name. An empty list is rejected; use "all" to leave out no tool's results.

                              - `type: "tool_reference"`

                                Must be "tool_reference".

                              - `name: string`

                                Name of the tool. Compared exactly, so upper and lower case letters are different.

                                minLength: 1, maxLength: 128

                        - `server_tool_results: BetaManagedAgentsWebFetchURLSourceToolFilter or null`

                          Which of the web_search and web_fetch tools' results contribute URLs that may be fetched. Null when not set, which allows both.

                        - `user_input: BetaManagedAgentsWebFetchURLSourceUserInput or null`

                          Whether URLs in the text of user messages may be fetched. Null when not set, which allows them.

                          - `BetaManagedAgentsWebFetchURLSourceAll object`

                            Every URL from this source may be fetched. This is the default.

                          - `BetaManagedAgentsWebFetchURLSourceNone object`

                            This source contributes no URLs that may be fetched.

                      - `allowed_domains: optional array of string`

                      - `blocked_domains: optional array of string`

                      - `max_content_tokens: optional number or null`

                        format: int32

                    - `BetaManagedAgentsWebSearchToolConfig object`

                      Configuration for the web_search tool.

                      - `type: "web_search"`

                      - `enabled: boolean`

                      - `name: "web_search"`

                      - `permission_policy: BetaManagedAgentsAlwaysAllowPolicy or BetaManagedAgentsAlwaysAskPolicy or BetaManagedAgentsAutoPolicy`

                        Permission policy for tool execution.

                        - `BetaManagedAgentsAlwaysAllowPolicy object`

                          Tool calls are automatically approved without user confirmation.

                        - `BetaManagedAgentsAlwaysAskPolicy object`

                          Tool calls require user confirmation before execution.

                        - `BetaManagedAgentsAutoPolicy object`

                          The server decides each tool call individually: it judges, from the tool, its input, and the session content so far, whether the call is safe to execute or high-risk, and evaluates it to allow when judged safe and to deny when judged high-risk. A call the server cannot reach a judgement on evaluates to ask, or for some causes to deny, for example when the organization is out of credits or has reached a spend limit.

                      - `allowed_domains: optional array of string`

                      - `blocked_domains: optional array of string`

                      - `user_location: optional BetaManagedAgentsUserLocation or null`

                        Approximate user location for search result localization.

                        - `type: "approximate"`

                          Location precision. Only "approximate" is supported.

                        - `city: optional string or null`

                          City name.

                          minLength: 1, maxLength: 255

                        - `country: optional string or null`

                          Two-letter ISO 3166-1 country code, uppercase.

                          pattern: ^[A-Z]{2}$

                        - `region: optional string or null`

                          Region or state name.

                          minLength: 1, maxLength: 255

                        - `timezone: optional string or null`

                          IANA timezone identifier, e.g. "America/Los_Angeles".

                          minLength: 1, maxLength: 255

                  - `default_config: BetaManagedAgentsAgentToolsetDefaultConfig`

                    Resolved default configuration for agent tools.

                    - `enabled: boolean`

                    - `permission_policy: BetaManagedAgentsAlwaysAllowPolicy or BetaManagedAgentsAlwaysAskPolicy or BetaManagedAgentsAutoPolicy`

                      Permission policy for tool execution.

                      - `BetaManagedAgentsAlwaysAllowPolicy object`

                        Tool calls are automatically approved without user confirmation.

                      - `BetaManagedAgentsAlwaysAskPolicy object`

                        Tool calls require user confirmation before execution.

                      - `BetaManagedAgentsAutoPolicy object`

                        The server decides each tool call individually: it judges, from the tool, its input, and the session content so far, whether the call is safe to execute or high-risk, and evaluates it to allow when judged safe and to deny when judged high-risk. A call the server cannot reach a judgement on evaluates to ask, or for some causes to deny, for example when the organization is out of credits or has reached a spend limit.

                - `BetaManagedAgentsMCPToolset object`

                  - `type: "mcp_toolset"`

                  - `configs: array of BetaManagedAgentsMCPToolConfig`

                    - `enabled: boolean`

                    - `name: string`

                    - `permission_policy: BetaManagedAgentsAlwaysAllowPolicy or BetaManagedAgentsAlwaysAskPolicy or BetaManagedAgentsAutoPolicy`

                      Permission policy for tool execution.

                      - `BetaManagedAgentsAlwaysAllowPolicy object`

                        Tool calls are automatically approved without user confirmation.

                      - `BetaManagedAgentsAlwaysAskPolicy object`

                        Tool calls require user confirmation before execution.

                      - `BetaManagedAgentsAutoPolicy object`

                        The server decides each tool call individually: it judges, from the tool, its input, and the session content so far, whether the call is safe to execute or high-risk, and evaluates it to allow when judged safe and to deny when judged high-risk. A call the server cannot reach a judgement on evaluates to ask, or for some causes to deny, for example when the organization is out of credits or has reached a spend limit.

                  - `default_config: BetaManagedAgentsMCPToolsetDefaultConfig`

                    Resolved default configuration for all tools from an MCP server.

                    - `enabled: boolean`

                    - `permission_policy: BetaManagedAgentsAlwaysAllowPolicy or BetaManagedAgentsAlwaysAskPolicy or BetaManagedAgentsAutoPolicy`

                      Permission policy for tool execution.

                      - `BetaManagedAgentsAlwaysAllowPolicy object`

                        Tool calls are automatically approved without user confirmation.

                      - `BetaManagedAgentsAlwaysAskPolicy object`

                        Tool calls require user confirmation before execution.

                      - `BetaManagedAgentsAutoPolicy object`

                        The server decides each tool call individually: it judges, from the tool, its input, and the session content so far, whether the call is safe to execute or high-risk, and evaluates it to allow when judged safe and to deny when judged high-risk. A call the server cannot reach a judgement on evaluates to ask, or for some causes to deny, for example when the organization is out of credits or has reached a spend limit.

                  - `mcp_server_name: string`

                - `BetaManagedAgentsCustomTool object`

                  A custom tool as returned in API responses.

                  - `type: "custom"`

                  - `description: string`

                  - `input_schema: BetaManagedAgentsCustomToolInputSchema`

                    JSON Schema for custom tool input parameters.

                    - `type: "object"`

                    - `properties: optional map[unknown] or null`

                    - `required: optional array of string or null`

                  - `name: string`

                  - `permission_policy: optional BetaManagedAgentsAlwaysAllowPolicy or BetaManagedAgentsAlwaysAskPolicy or BetaManagedAgentsAutoPolicy`

                    Permission policy for this tool. Can be absent when none was set, which means always_allow.

                    - `BetaManagedAgentsAlwaysAllowPolicy object`

                      Tool calls are automatically approved without user confirmation.

                    - `BetaManagedAgentsAlwaysAskPolicy object`

                      Tool calls require user confirmation before execution.

                    - `BetaManagedAgentsAutoPolicy object`

                      The server decides each tool call individually: it judges, from the tool, its input, and the session content so far, whether the call is safe to execute or high-risk, and evaluates it to allow when judged safe and to deny when judged high-risk. A call the server cannot reach a judgement on evaluates to ask, or for some causes to deny, for example when the organization is out of credits or has reached a spend limit.

                - `BetaManagedAgentsMemoryToolset20261030 object`

                  The memory toolset of an agent, with every default filled in.

                  - `type: "memory_toolset_20261030"`

                  - `configs: array of BetaManagedAgentsMemoryToolConfig`

                    The entries the request sent, in its order. Empty if it sent none.

                    - `type: BetaManagedAgentsMemoryToolName`

                      The same value as `name`.

                      - `"memory_list"`

                      - `"memory_read"`

                      - `"memory_search"`

                      - `"memory_write"`

                      - `"memory_str_replace"`

                      - `"memory_append"`

                      - `"memory_delete"`

                    - `enabled: boolean`

                    - `name: BetaManagedAgentsMemoryToolName`

                      Memory tool identifier. `memory_list`, `memory_read` and `memory_search` read. `memory_write`, `memory_str_replace`, `memory_append` and `memory_delete` write.

                    - `permission_policy: BetaManagedAgentsAlwaysAllowPolicy or BetaManagedAgentsAlwaysAskPolicy or BetaManagedAgentsAutoPolicy`

                      Permission policy for tool execution.

                      - `BetaManagedAgentsAlwaysAllowPolicy object`

                        Tool calls are automatically approved without user confirmation.

                      - `BetaManagedAgentsAlwaysAskPolicy object`

                        Tool calls require user confirmation before execution.

                      - `BetaManagedAgentsAutoPolicy object`

                        The server decides each tool call individually: it judges, from the tool, its input, and the session content so far, whether the call is safe to execute or high-risk, and evaluates it to allow when judged safe and to deny when judged high-risk. A call the server cannot reach a judgement on evaluates to ask, or for some causes to deny, for example when the organization is out of credits or has reached a spend limit.

                  - `default_config: BetaManagedAgentsAgentToolsetDefaultConfig`

                    Resolved default configuration for agent tools.

              - `version: number`

                Version of the agent the snapshot was taken from.

                format: int32

      - `name: string`

        Human-readable name of the agent.

      - `skills: array of BetaManagedAgentsSandboxSkill`

        Folders of skills available to the agent, with `{session_id}` filled in.

        - `BetaManagedAgentsSandboxPathSkill object`

          A folder in the session's sandbox that contains skills, as returned in API responses.

        - `BetaManagedAgentsS3MountSkill object`

          An S3 folder that contains skills, as returned in API responses.

      - `system: string or null`

        System prompt. Null if unset.

      - `tools: array of BetaManagedAgentsBedrockAgentTool`

        Tool configurations available to the agent.

        - `BetaManagedAgentsAgentToolset20260401 object`

        - `BetaManagedAgentsMCPToolset object`

        - `BetaManagedAgentsCustomTool object`

          A custom tool as returned in API responses.

        - `BetaManagedAgentsMemoryToolset20261030 object`

          The memory toolset of an agent, with every default filled in.

      - `version: number`

        Version of the agent the session was created from.

        format: int32

    - `budget: optional BetaManagedAgentsBudgetLimit or null`

      The session's budget after the update: the new budget when set or replaced, or null when the update removed it. Present only when the update changed the budget.

      - `type: "limit"`

      - `max_list_cost: BetaMonetaryAmount`

        Maximum list cost the session may accrue. List price is used regardless of any negotiated discount, so the cap fires at or before the actual charge.

        - `amount: string`

          Amount in minor units of the currency, as an integer decimal string with no leading zeros: "2500" is $25.00 and "50" is fifty cents. A string rather than a number so no float rounding is ever applied.

          maxLength: 19, pattern: ^(0|[1-9]\d*)$

        - `currency: BetaCurrency`

          Uppercase ISO-4217 currency code. `USD` is the only currency currently supported; the accepted set is closed and grows only when a new currency is priced.

    - `metadata: optional map[string]`

      The session's full metadata after the update, when this field has entries. If the field is absent or `{}`, the metadata did not change or was cleared. To get the metadata, read the session.

    - `title: optional string`

      The session's new title. Present only when the update changed it.

  - `BetaManagedAgentsSessionDeletedEvent object`

    Emitted when a session has been deleted. Terminates any active event stream — no further events will be emitted for this session.

    - `type: "session.deleted"`

    - `id: string`

      Unique identifier for this event.

    - `processed_at: string`

      Timestamp when the session was deleted.

      format: date-time

  - `BetaManagedAgentsSessionUsageEvent object`

    Periodic snapshot of the session's cumulative usage and tracked list cost.

    - `type: "session.usage"`

    - `id: string`

      Unique identifier for this event.

    - `processed_at: string`

      Timestamp when the snapshot was taken.

      format: date-time

    - `usage: BetaManagedAgentsSessionUsageSnapshot`

      The session's cumulative usage at the snapshot time.

      - `active_seconds: optional number`

        Cumulative time in seconds during which the session had at least one thread in running status. Overlapping activity from concurrent threads is counted once. This is the duration the session's runtime cost is priced on.

        format: double

      - `cache_creation: optional BetaManagedAgentsCacheCreationUsage`

        Tokens used to create prompt cache entries, broken down by cache TTL.

        - `ephemeral_1h_input_tokens: optional number`

          Tokens used to create 1-hour ephemeral cache entries.

          format: int64

        - `ephemeral_5m_input_tokens: optional number`

          Tokens used to create 5-minute ephemeral cache entries.

          format: int64

      - `cache_read_input_tokens: optional number`

        Total tokens read from prompt cache.

        format: int64

      - `input_tokens: optional number`

        Total input tokens consumed across all turns.

        format: int64

      - `list_cost: optional BetaMonetaryAmount`

        Cumulative list cost of the session across all turns, priced at public list rates.

      - `output_tokens: optional number`

        Total output tokens generated across all turns.

        format: int64

      - `server_tool_use: optional BetaManagedAgentsServerToolUsage`

        Cumulative server-executed tool usage across all turns.

        - `web_fetch_requests: optional number`

          Number of server-executed web fetch requests.

          format: int32

        - `web_search_requests: optional number`

          Number of server-executed web search requests.

          format: int32

    - `budget: optional BetaManagedAgentsBudgetLimit or null`

      The session's configured budget at the snapshot time, or null when the session has no budget.

  - `BetaManagedAgentsBedrockAgentMCPElicitationEvent object`

    An MCP server needs a person to act before it can finish a tool call, for example to sign in or give consent at a link. MCP calls this an elicitation. The person is the one who signed in through an identity provider and created the session: the `person_actor` in the session's `created_by`. The service sends this event only on a session that a person created and whose agent names a gateway that takes the person's token. On any other session, for example one whose `created_by` is a `role_actor`, a tool call whose MCP server asks ends with an error result.

    Show the request to the person, then send a `user.mcp_elicitation_response` event. Until then, or until a `user.interrupt` reaches the thread, the call waits. Such an interrupt ends the tool call with an error result, and the service applies no answer after it. The wait has no default answer and no time limit, but you can answer only while the session accepts events: a terminated or archived session accepts none. If the person needs a new link, send `accept`. A new link comes only if the MCP server asks again.

    Act on this event when it arrives. Do not wait for `session.status_idle`, which comes only when every thread is idle. The `session.thread_status_idle` event of the waiting thread has `stop_reason.type` `requires_action`, and its `stop_reason.event_ids` holds this event's id.

    - `type: "agent.mcp_elicitation"`

    - `id: string`

      Identifier for this event. A child thread's event has two copies, one in each stream, with the same id. A `user.mcp_elicitation_response` names it in `mcp_elicitation_id`.

      pattern: ^sevt_(local_)?01[1-9A-HJ-NP-Za-km-z]{22}$

    - `mcp_server_name: string`

      Name of the MCP server that asks. It is the same name as on the `agent.mcp_tool_use` event of the waiting call, and it names an entry of `mcp_servers` on the agent whose thread made the call.

    - `mcp_tool_use_id: string`

      The id of the `agent.mcp_tool_use` event of the waiting call. That event has the tool's name. If a child thread made the call, that event may be in the child thread's stream and not in the primary thread's stream. On the primary thread's copy of this event, `session_thread_id` names that thread.

      pattern: ^sevt_(local_)?01[1-9A-HJ-NP-Za-km-z]{22}$

    - `processed_at: string`

      Timestamp when this event was processed.

      format: date-time

    - `request: BetaManagedAgentsBedrockMCPElicitationRequest`

      What the MCP server asks the person to do.

      - `BetaManagedAgentsBedrockMCPElicitationURLRequest object`

        A link that the MCP server asks the person to open. The MCP server writes both the link and the message, and the service checks the form of the link and its host, not the page that it leads to. Every AWS account shares that host, so the host does not show who made the link or where it leads. Treat the link and the message as untrusted content from the MCP server. Show the person the whole link and which MCP server asks (`mcp_server_name` on the `agent.mcp_elicitation` event). Do not fetch or open the link until the person chooses to. Open it in a browser view that neither your application nor a model can read.

        - `type: "url"`

        - `message: string`

          Plain text from the MCP server, at most 10,000 characters. Empty when the MCP server gave none. The service takes the link out of this text: a word that holds the link's host reads `[link removed]`, and the whole text reads `[link removed]` when another word holds a part of the link that can be secret. Show it as plain text. Do not turn any address in it into a clickable link.

        - `url: string or null`

          The link, an `https` address of at most 8,192 bytes on the host `bedrock-agentcore.{region}.amazonaws.com`, where `{region}` is the AWS Region in the gateway's `gateway_arn`, with no port, user name or password. Only the person who created the session can read it. Every other caller gets null: to get the link, your application must read this event while signed in as that person.

    - `session_thread_id: string or null`

      The id of the child thread that made the call. It has a value only on the copy of this event in the primary thread's stream. Null on the child thread's own stream, and when the primary thread made the call. Both copies have the same `id`, so answer once.

      pattern: ^sthr_(local_)?01[1-9A-HJ-NP-Za-km-z]{22}$

  - `BetaManagedAgentsBedrockUserMCPElicitationResponseEvent object`

    An answer to an `agent.mcp_elicitation`, as the service returns it. The event list holds only the answer that the service applied. The response to your send-events request holds this event for every answer, even for an answer that the service did not apply.

    - `type: "user.mcp_elicitation_response"`

    - `id: string`

      Unique identifier for this event.

      pattern: ^sevt_(local_)?01[1-9A-HJ-NP-Za-km-z]{22}$

    - `mcp_elicitation_id: string`

      The id of the `agent.mcp_elicitation` event that this answers.

      pattern: ^sevt_(local_)?01[1-9A-HJ-NP-Za-km-z]{22}$

    - `processed_at: string or null`

      Timestamp when the service applied the answer. Null until then, so it is always null in the response to your send-events request.

      format: date-time

    - `response: BetaManagedAgentsBedrockMCPElicitationResponse`

      The answer. More types can be added: if you read a type that you do not recognize, treat the elicitation as answered.

      - `BetaManagedAgentsBedrockMCPElicitationAccept object`

        Send this in any of three cases: your application has completed the consent (see the parameters of `user.mcp_elicitation_response`), the person has already given the same consent at a different link, or the person needs a new link. The service then makes the tool call again with the same input, and writes no second `agent.mcp_tool_use` event. If the tool is by then removed or disabled, or the `mcp_servers` entry of that name has changed, the service does not make the call, and the tool call ends with an error result. If the first call already changed something, that change can happen twice. `accept` does not show that the consent succeeded: only the MCP server knows that, and it can ask again with a new `agent.mcp_elicitation`.

        - `type: "accept"`

      - `BetaManagedAgentsBedrockMCPElicitationDecline object`

        The person said no. The tool call ends with an error result.

        - `type: "decline"`

      - `BetaManagedAgentsBedrockMCPElicitationCancel object`

        The person left without choosing. The tool call ends with an error result.

        - `type: "cancel"`

    - `sent_by: BetaManagedAgentsCallerIdentity or null`

      The caller that sent this event. Null when no sender was recorded.

    - `session_thread_id: string or null`

      The id of the child thread that waited. Null if the primary thread made the call. It can also be null in the response to your send-events request, for an answer that the service did not apply. This event is in the primary thread's stream.

      pattern: ^sthr_(local_)?01[1-9A-HJ-NP-Za-km-z]{22}$

  - `BetaManagedAgentsSpanModelRequestStartEvent object`

    Emitted when a model request is initiated by the agent.

    - `type: "span.model_request_start"`

    - `id: string`

      Unique identifier for this event.

    - `processed_at: string`

      Timestamp when the model request started.

      format: date-time

  - `BetaManagedAgentsSpanModelRequestEndEvent object`

    Emitted when a model request completes.

    - `type: "span.model_request_end"`

    - `id: string`

      Unique identifier for this event.

    - `is_error: boolean or null`

      Whether the model request resulted in an error.

    - `model_request_start_id: string`

      The id of the corresponding `span.model_request_start` event.

    - `model_usage: BetaManagedAgentsSpanModelUsage`

      Token usage for this model request.

      - `cache_creation_input_tokens: number`

        Tokens used to create prompt cache in this request.

        format: int32

      - `cache_read_input_tokens: number`

        Tokens read from prompt cache in this request.

        format: int32

      - `input_tokens: number`

        Input tokens consumed by this request.

        format: int32

      - `output_tokens: number`

        Output tokens generated by this request.

        format: int32

      - `speed: optional "standard" or "fast" or null`

        Inference speed tier this request actually ran at. Mirrors `usage.speed` on /v1/messages. Only present when the fast-mode beta is active.

        - `"standard"`

        - `"fast"`

    - `processed_at: string`

      Timestamp when the model request completed.

      format: date-time

  - `BetaManagedAgentsSpanOutcomeEvaluationStartEvent object`

    Emitted when an outcome evaluation cycle begins.

    - `type: "span.outcome_evaluation_start"`

    - `id: string`

      Unique identifier for this event.

    - `iteration: number`

      0-indexed revision cycle. 0 is the first evaluation; 1 is the re-evaluation after the first revision; etc.

      format: int32

    - `outcome_id: string`

      The `outc_` ID of the outcome being evaluated.

    - `processed_at: string`

      Timestamp when outcome evaluation started.

      format: date-time

  - `BetaManagedAgentsSpanOutcomeEvaluationOngoingEvent object`

    Periodic heartbeat emitted while an outcome evaluation cycle is in progress. Distinguishes 'evaluation is actively running' from 'evaluation is stuck' between the corresponding `span.outcome_evaluation_start` and `span.outcome_evaluation_end` events.

    - `type: "span.outcome_evaluation_ongoing"`

    - `id: string`

      Unique identifier for this event.

    - `iteration: number`

      0-indexed revision cycle, matching the corresponding `span.outcome_evaluation_start`.

      format: int32

    - `outcome_id: string`

      The `outc_` ID of the outcome being evaluated.

    - `processed_at: string`

      Timestamp when this heartbeat was emitted.

      format: date-time

  - `BetaManagedAgentsSpanOutcomeEvaluationEndEvent object`

    Emitted when an outcome evaluation cycle completes. Carries the verdict and aggregate token usage. A verdict of `needs_revision` means another evaluation cycle follows; `satisfied`, `max_iterations_reached`, `failed`, or `interrupted` are terminal — no further evaluation cycles follow.

    - `type: "span.outcome_evaluation_end"`

    - `id: string`

      Unique identifier for this event.

    - `explanation: string`

      Human-readable explanation of the verdict. For `needs_revision`, describes which criteria failed and why.

    - `iteration: number`

      0-indexed revision cycle, matching the corresponding `span.outcome_evaluation_start`.

      format: int32

    - `outcome_evaluation_start_id: string`

      The id of the corresponding `span.outcome_evaluation_start` event.

    - `outcome_id: string`

      The `outc_` ID of the outcome being evaluated.

    - `processed_at: string`

      Timestamp when outcome evaluation ended.

      format: date-time

    - `result: string`

      Evaluation verdict. 'satisfied': criteria met, session goes idle. 'needs_revision': criteria not met, another revision cycle follows. 'max_iterations_reached': evaluation budget exhausted with criteria still unmet — one final acknowledgment turn follows before the session goes idle, but no further evaluation runs. 'failed': grader determined the rubric does not apply to the deliverables. 'interrupted': user sent an interrupt while evaluation was in progress.

    - `usage: BetaManagedAgentsSpanModelUsage`

      Aggregate token usage for this evaluation cycle. Sums across all grader model requests within the cycle.

- `next_page: optional string`

  Opaque cursor for the next page. Omitted when there are no more results.

  pattern: ^page_[A-Za-z0-9_-]+$

### Example

```bash
curl https://bedrock.$AWS_REGION.amazonaws.com/anthropic/v1/sessions/$SESSION_ID/events \
    -H 'anthropic-version: 2026-10-21' \
    -H 'anthropic-beta: managed-agents-2026-04-01' \
    --aws-sigv4 "aws:amz:$AWS_REGION:bedrock" \
    --user "$AWS_ACCESS_KEY_ID:$AWS_SECRET_ACCESS_KEY" \
    -H "x-amz-security-token: $AWS_SESSION_TOKEN"
```

#### Response (200)

```json
{
  "data": [
    {
      "id": "sevt_011CZkZGPp1iBcp4kaQSihUm",
      "content": [
        {
          "text": "Summarize claim 2291.",
          "type": "text"
        }
      ],
      "sent_by": {
        "arn": "arn:aws:iam::111122223333:role/ExampleRole",
        "role_id": "AROAEXAMPLEID",
        "type": "role_actor"
      },
      "type": "user.message",
      "processed_at": "2026-03-15T10:00:00Z"
    }
  ],
  "next_page": "page_N"
}
```

## Send Events

**POST** `/anthropic/v1/sessions/{session_id}/events`

Sends events to the session. Unless it holds only `user.interrupt` events, the request tries to start the session's sandbox if none is running. In a session that has an `s3_mount` or `s3_object` resource, the request does not wait for the sandbox: if the sandbox does not start, the request still succeeds. In such a session, `session.error` events report a failed mount or copy, or a `working_directory` that cannot be created, and can report other causes. Messages the session accepted are kept if the sandbox does not start, so do not send them again. In a session with no S3 resource and no S3 skills folder, the request can wait for the sandbox and fail if it does not start.

### Path parameters

- `session_id: string`

  Session ID to send events to.

### Headers

- `"anthropic-version": optional string`

  The version of the Claude API you want to use.

  Read more about versioning and our version history [here](https://platform.claude.com/docs/en/api/versioning?sdk=http).

- `"anthropic-beta": optional array of AnthropicBeta`

  This endpoint is in beta: requests must send `managed-agents-2026-04-01` in this header.

  - `string`

  - `"computer-use-2024-10-22"`

  - `"computer-use-2025-01-24"`

  - `"output-128k-2025-02-19"`

  - `"mcp-client-2025-04-04"`

  - `"mcp-client-2025-11-20"`

  - `"dev-full-thinking-2025-05-14"`

  - `"interleaved-thinking-2025-05-14"`

  - `"code-execution-2025-05-22"`

  - `"context-1m-2025-08-07"`

  - `"context-management-2025-06-27"`

  - `"model-context-window-exceeded-2025-08-26"`

  - `"fast-mode-2026-02-01"`

  - `"output-300k-2026-03-24"`

  - `"user-profiles-2026-03-24"`

  - `"user-profiles-2026-08-18"`

  - `"user-profiles-2026-09-04"`

  - `"advisor-tool-2026-03-01"`

  - `"managed-agents-2026-04-01"`

  - `"dreaming-2026-04-21"`

  - `"thinking-token-count-2026-05-13"`

  - `"server-side-fallback-2026-06-01"`

  - `"server-side-fallback-2026-07-01"`

  - `"fallback-credit-2026-06-01"`

  - `"fallback-credit-2026-07-01"`

  - `"agent-memory-2026-07-22"`

  - `"mid-conversation-tool-changes-2026-07-01"`

  - `"compact-2026-01-12"`

  - `"computer-use-2025-11-24"`

  - `"mcp-tunnels-2026-06-22"`

  - `"structured-outputs-2025-11-13"`

  - `"task-budgets-2026-03-13"`

  - `"thinking-display-updates-2026-08-18"`

  - `"mid-conversation-output-config-2026-07-01"`

  - `"thinking-binding-controls-2026-08-01"`

  - `"mid-conversation-system-clear-at-2026-08-21"`

  - `"compact-2026-09-04"`

  - `"inline-tools-2026-09-15"`

  - `"mcp-client-2026-09-15"`

  - `"ce-plugins-2026-09-01"`

  - `"spend-limit-reads-2026-09-26"`

  - `"telemetry-destinations-2026-08-11"`

  - `"webhooks-2026-10-07"`

  - `"admin-user-sign-out-2026-10-08"`

  - `"message-threads-2026-08-12"`

  - `"analytics-usage-cost-2026-08-24"`

  - `"experimental-claude-tag-2026-10-21"`

  - `"admin-ip-allowlist-2026-10-22"`

  - `"ce-claude-code-managed-settings-2026-10-06"`

  - `"ce-connectors-2026-09-16"`

  - `"ce-project-tags-2026-10-09"`

  - `"efs-2026-10-01"`

  - `"google-managed-data-controls-2026-09-01"`

  - `"mcp-client-2026-11-21"`

  - `"platform-efs-attestation-2026-11-05"`

  - `"resumption-2026-10-08"`

  - `"thinking-display-titles-2026-12-01"`

  - `"user-profiles-billing-2026-10-01"`

### Body parameters

- `events: array of BetaManagedAgentsBedrockEventParams`

  Events to send to the `session`, applied in order. Maximum 1000 events.

  - `BetaManagedAgentsBedrockUserMessageEventParams object`

    Parameters for sending a user message to the session.

    - `type: "user.message"`

    - `content: array of BetaManagedAgentsBedrockUserContentBlock`

      Array of content blocks for the user message.

      - `BetaManagedAgentsTextBlock object`

        Regular text content.

        - `type: "text"`

        - `text: string`

          The text content.

          minLength: 1

      - `BetaManagedAgentsBedrockImageBlock object`

        Image content, specified directly as base64 data. Amazon Bedrock does not take an image by URL or by file ID.

        - `type: "image"`

        - `source: BetaManagedAgentsBedrockImageSource`

          The source of the image data.

          - `BetaManagedAgentsBase64ImageSource object`

            Base64-encoded image data.

            - `type: "base64"`

            - `data: string`

              Base64-encoded image data.

              minLength: 1

            - `media_type: string`

              MIME type of the image (e.g., "image/png", "image/jpeg", "image/gif", "image/webp").

              minLength: 1

      - `BetaManagedAgentsBedrockDocumentBlock object`

        Document content, specified directly as base64 data or as text. Amazon Bedrock does not take a document by URL or by file ID. A base64 document must be a PDF, with `media_type` set to `application/pdf`.

        - `type: "document"`

        - `source: BetaManagedAgentsBedrockDocumentSource`

          The source of the document data.

          - `BetaManagedAgentsBase64DocumentSource object`

            Base64-encoded document data.

            - `type: "base64"`

            - `data: string`

              Base64-encoded document data.

              minLength: 1

            - `media_type: string`

              MIME type of the document (e.g., "application/pdf").

              minLength: 1

          - `BetaManagedAgentsPlainTextDocumentSource object`

            Plain text document content.

            - `type: "text"`

            - `data: string`

              The plain text content.

              minLength: 1

            - `media_type: "text/plain"`

              MIME type of the text content. Must be "text/plain".

        - `context: optional string or null`

          Additional context about the document for the model.

        - `title: optional string or null`

          The title of the document.

  - `BetaManagedAgentsUserInterruptEventParams object`

    Parameters for sending an interrupt to pause the agent.

    - `type: "user.interrupt"`

    - `session_thread_id: optional string or null`

      If absent, interrupts every non-archived thread in a multiagent session (or the primary alone in a single-agent session). If present, interrupts only the named thread.

  - `BetaManagedAgentsUserToolConfirmationEventParams object`

    Parameters for confirming or denying a tool execution request.

    - `type: "user.tool_confirmation"`

    - `result: "allow" or "deny"`

      The confirmation result: 'allow' or 'deny'.

      - `"allow"`

      - `"deny"`

    - `tool_use_id: string`

      The id of the `agent.tool_use`, `agent.mcp_tool_use` or `agent.custom_tool_use` event this confirmation answers. That event has `evaluated_permission` `ask`. Answer as soon as it arrives. A `session.status_idle` [event's](https://platform.claude.com/docs/en/api/beta/sessions/events/list?sdk=http#beta_managed_agents_session_requires_action.event_ids) `stop_reason.event_ids` field can also list the id, but that event can come much later, or never.

      minLength: 1, maxLength: 128

    - `deny_message: optional string or null`

      Optional message providing context for a 'deny' decision. Only allowed when result is 'deny'.

      maxLength: 10000

  - `BetaManagedAgentsUserCustomToolResultEventParams object`

    Parameters for providing the result of a custom tool execution.

    - `type: "user.custom_tool_result"`

    - `custom_tool_use_id: string`

      The id of the `agent.custom_tool_use` event this result corresponds to. A `session.status_idle` [event's](https://platform.claude.com/docs/en/api/beta/sessions/events/list?sdk=http#beta_managed_agents_session_requires_action.event_ids) `stop_reason.event_ids` field can also list the id, but that event can come much later, or never.

      minLength: 1, maxLength: 128

    - `content: optional array of BetaManagedAgentsTextBlock or BetaManagedAgentsImageBlock or BetaManagedAgentsDocumentBlock or BetaManagedAgentsSearchResultBlock`

      The result content returned by the tool.

      - `BetaManagedAgentsTextBlock object`

        Regular text content.

      - `BetaManagedAgentsImageBlock object`

        Image content specified directly as base64 data or as a reference via a URL.

        - `type: "image"`

        - `source: BetaManagedAgentsBase64ImageSource or BetaManagedAgentsURLImageSource or BetaManagedAgentsFileImageSource`

          The source of the image data.

          - `BetaManagedAgentsBase64ImageSource object`

            Base64-encoded image data.

          - `BetaManagedAgentsURLImageSource object`

            Image referenced by URL.

            - `type: "url"`

            - `url: string`

              URL of the image to fetch.

              minLength: 1

          - `BetaManagedAgentsFileImageSource object`

            Image referenced by file ID.

            - `type: "file"`

            - `file_id: string`

              ID of a previously uploaded file.

              minLength: 1

      - `BetaManagedAgentsDocumentBlock object`

        Document content, either specified directly as base64 data, as text, or as a reference via a URL.

        - `type: "document"`

        - `source: BetaManagedAgentsBase64DocumentSource or BetaManagedAgentsPlainTextDocumentSource or BetaManagedAgentsURLDocumentSource or BetaManagedAgentsFileDocumentSource`

          The source of the document data.

          - `BetaManagedAgentsBase64DocumentSource object`

            Base64-encoded document data.

          - `BetaManagedAgentsPlainTextDocumentSource object`

            Plain text document content.

          - `BetaManagedAgentsURLDocumentSource object`

            Document referenced by URL.

            - `type: "url"`

            - `url: string`

              URL of the document to fetch.

              minLength: 1

          - `BetaManagedAgentsFileDocumentSource object`

            Document referenced by file ID.

            - `type: "file"`

            - `file_id: string`

              ID of a previously uploaded file.

              minLength: 1

        - `context: optional string or null`

          Additional context about the document for the model.

        - `title: optional string or null`

          The title of the document.

      - `BetaManagedAgentsSearchResultBlock object`

        A block containing a web search result.

        - `type: "search_result"`

        - `citations: BetaManagedAgentsSearchResultCitations`

          Citation settings for this search result.

          - `enabled: boolean`

            Whether citations are enabled for this search result.

        - `content: array of BetaManagedAgentsSearchResultContent`

          Array of text content blocks from the search result.

          - `type: "text"`

          - `text: string`

            The text content.

            minLength: 1

        - `source: string`

          The URL source of the search result.

          minLength: 1

        - `title: string`

          The title of the search result.

          minLength: 1

    - `is_error: optional boolean or null`

      Whether the tool execution resulted in an error.

  - `BetaManagedAgentsSystemMessageEventParams object`

    Privileged context for the accompanying turn and all subsequent turns, appended to the session's system context as a `role: "system"` turn rather than replacing the top-level system prompt. At most one per request: it must be the final event and immediately follow the `user.message`, `user.tool_result`, or `user.custom_tool_result` it accompanies. Only supported on models that accept mid-conversation system messages.

    - `type: "system.message"`

    - `content: array of BetaManagedAgentsSystemContentBlock`

      System content blocks to append. Text-only.

      - `type: "text"`

      - `text: string`

        The text content.

        minLength: 1

  - `BetaManagedAgentsBedrockUserMCPElicitationResponseEventParams object`

    Parameters for answering an `agent.mcp_elicitation` event. Your application must send it while signed in as the person who created the session. Signing in at the link does not complete a consent: after it, the browser returns to your application, and your application reports that return on a route that AWS defines, with the credentials of whoever is signed in to your application in that browser.

    Send `accept` after that step, or in the other cases that `accept` lists. Amazon Bedrock can also send `accept` after that step, as the person. A second answer has no effect, so your application can always send its own. Send `decline` if the person says no, and `cancel` if the person leaves without choosing. An answer, an interrupt, an archive or a delete does not disable the link or take back a consent.

    The service applies only the first answer. A 200 response does not show that the service applied your answer. On a session that accepts events, a repeated answer gets a 200 response, and so does an answer after the call has ended. To find the applied answer, look in the session's event list, not a child thread's, for an event with this `mcp_elicitation_id`. If there is none, the elicitation still waits only if its id is in `stop_reason.event_ids` of the latest status event of a thread that is not `terminated`.

    A send-events request that holds this event can also hold other `user.mcp_elicitation_response` events and `user.interrupt` events, and fails with a 400 error if it holds any other type. Events apply in the order sent, so an `accept` followed by a `user.interrupt` that reaches the thread makes no tool call. If the service does not support MCP elicitation, a request that holds this event fails with a 400 error.

    - `type: "user.mcp_elicitation_response"`

    - `mcp_elicitation_id: string`

      The id of the `agent.mcp_elicitation` event to answer. 1-128 characters, starting with `sevt_`. An id that matches no such event in the session fails with a 400 error. When the error has details, `error.details.error_code` is `mcp_elicitation_not_found`.

      minLength: 1, maxLength: 128, pattern: ^sevt_

    - `response: BetaManagedAgentsBedrockMCPElicitationResponse`

      The answer, as an object with `type` set to `accept`, `decline` or `cancel`, for example `{"type": "accept"}`.

      - `BetaManagedAgentsBedrockMCPElicitationAccept object`

        Send this in any of three cases: your application has completed the consent (see the parameters of `user.mcp_elicitation_response`), the person has already given the same consent at a different link, or the person needs a new link. The service then makes the tool call again with the same input, and writes no second `agent.mcp_tool_use` event. If the tool is by then removed or disabled, or the `mcp_servers` entry of that name has changed, the service does not make the call, and the tool call ends with an error result. If the first call already changed something, that change can happen twice. `accept` does not show that the consent succeeded: only the MCP server knows that, and it can ask again with a new `agent.mcp_elicitation`.

        - `type: "accept"`

      - `BetaManagedAgentsBedrockMCPElicitationDecline object`

        The person said no. The tool call ends with an error result.

        - `type: "decline"`

      - `BetaManagedAgentsBedrockMCPElicitationCancel object`

        The person left without choosing. The tool call ends with an error result.

        - `type: "cancel"`

### Returns

- `BetaManagedAgentsSendBedrockSessionEvents object`

  Events that were successfully sent to the session.

  - `data: array of BetaManagedAgentsBedrockInputEvent`

    Sent events

    - `BetaManagedAgentsBedrockUserMessageEvent object`

      A user message event in the session conversation.

      - `type: "user.message"`

      - `id: string`

        Unique identifier for this event.

        pattern: ^sevt_(local_)?01[1-9A-HJ-NP-Za-km-z]{22}$

      - `content: array of BetaManagedAgentsTextBlock or BetaManagedAgentsImageBlock or BetaManagedAgentsDocumentBlock or BetaManagedAgentsRedactedBlock`

        Array of content blocks comprising the user message.

        - `BetaManagedAgentsTextBlock object`

          Regular text content.

          - `type: "text"`

          - `text: string`

            The text content.

            minLength: 1

        - `BetaManagedAgentsImageBlock object`

          Image content specified directly as base64 data or as a reference via a URL.

          - `type: "image"`

          - `source: BetaManagedAgentsBase64ImageSource or BetaManagedAgentsURLImageSource or BetaManagedAgentsFileImageSource`

            The source of the image data.

            - `BetaManagedAgentsBase64ImageSource object`

              Base64-encoded image data.

              - `type: "base64"`

              - `data: string`

                Base64-encoded image data.

                minLength: 1

              - `media_type: string`

                MIME type of the image (e.g., "image/png", "image/jpeg", "image/gif", "image/webp").

                minLength: 1

            - `BetaManagedAgentsURLImageSource object`

              Image referenced by URL.

              - `type: "url"`

              - `url: string`

                URL of the image to fetch.

                minLength: 1

            - `BetaManagedAgentsFileImageSource object`

              Image referenced by file ID.

              - `type: "file"`

              - `file_id: string`

                ID of a previously uploaded file.

                minLength: 1

        - `BetaManagedAgentsDocumentBlock object`

          Document content, either specified directly as base64 data, as text, or as a reference via a URL.

          - `type: "document"`

          - `source: BetaManagedAgentsBase64DocumentSource or BetaManagedAgentsPlainTextDocumentSource or BetaManagedAgentsURLDocumentSource or BetaManagedAgentsFileDocumentSource`

            The source of the document data.

            - `BetaManagedAgentsBase64DocumentSource object`

              Base64-encoded document data.

              - `type: "base64"`

              - `data: string`

                Base64-encoded document data.

                minLength: 1

              - `media_type: string`

                MIME type of the document (e.g., "application/pdf").

                minLength: 1

            - `BetaManagedAgentsPlainTextDocumentSource object`

              Plain text document content.

              - `type: "text"`

              - `data: string`

                The plain text content.

                minLength: 1

              - `media_type: "text/plain"`

                MIME type of the text content. Must be "text/plain".

            - `BetaManagedAgentsURLDocumentSource object`

              Document referenced by URL.

              - `type: "url"`

              - `url: string`

                URL of the document to fetch.

                minLength: 1

            - `BetaManagedAgentsFileDocumentSource object`

              Document referenced by file ID.

              - `type: "file"`

              - `file_id: string`

                ID of a previously uploaded file.

                minLength: 1

          - `context: optional string or null`

            Additional context about the document for the model.

          - `title: optional string or null`

            The title of the document.

        - `BetaManagedAgentsRedactedBlock object`

          Placeholder for content withheld by Anthropic model policy.

          - `type: "redacted"`

      - `sent_by: BetaManagedAgentsCallerIdentity or null`

        The caller that sent this event. Null when no sender was recorded.

        - `BetaManagedAgentsPersonActor object`

          A person who signed in through an identity provider.

          - `type: "person_actor"`

          - `issuer: string`

            The person's identity provider.

            maxLength: 512

          - `subject: string`

            The person's subject at that identity provider.

            maxLength: 1024

        - `BetaManagedAgentsRoleActor object`

          An IAM role.

          - `type: "role_actor"`

          - `arn: string`

            The IAM role's ARN.

            maxLength: 768

          - `role_id: string`

            The IAM role's unique ID.

            maxLength: 128

        - `BetaManagedAgentsIAMUserActor object`

          An IAM user.

          - `type: "iam_user_actor"`

          - `arn: string`

            The IAM user's ARN at the time of the request. Renaming the user changes its ARN and not its ID.

            maxLength: 768

          - `iam_user_id: string`

            The IAM user's unique ID.

            maxLength: 128

        - `BetaManagedAgentsRootUserActor object`

          The root user of an AWS account.

          - `type: "root_user_actor"`

          - `arn: string`

            The root user's ARN.

            maxLength: 768

      - `processed_at: optional string`

        Timestamp when the agent finished processing this message. Omitted while the event is queued.

        format: date-time

    - `BetaManagedAgentsBedrockUserInterruptEvent object`

      An interrupt event that pauses agent execution and returns control to the user.

      - `type: "user.interrupt"`

      - `id: string`

        Unique identifier for this event.

        pattern: ^sevt_(local_)?01[1-9A-HJ-NP-Za-km-z]{22}$

      - `sent_by: BetaManagedAgentsCallerIdentity or null`

        The caller that sent this event. Null when no sender was recorded.

      - `processed_at: optional string`

        Timestamp when the interrupt was processed. Omitted while the event is queued.

        format: date-time

      - `session_thread_id: optional string`

        If absent, interrupts every non-archived thread in a multiagent session (or the primary alone in a single-agent session). If present, interrupts only the named thread.

        pattern: ^sthr_(local_)?01[1-9A-HJ-NP-Za-km-z]{22}$

    - `BetaManagedAgentsBedrockUserToolConfirmationEvent object`

      A tool confirmation event that approves or denies a pending tool execution.

      - `type: "user.tool_confirmation"`

      - `id: string`

        Unique identifier for this event.

        pattern: ^sevt_(local_)?01[1-9A-HJ-NP-Za-km-z]{22}$

      - `result: "allow" or "deny"`

        The confirmation result: 'allow' or 'deny'.

        - `"allow"`

        - `"deny"`

      - `sent_by: BetaManagedAgentsCallerIdentity or null`

        The caller that sent this event. Null when no sender was recorded.

      - `tool_use_id: string`

        The id of the `agent.tool_use`, `agent.mcp_tool_use` or `agent.custom_tool_use` event this confirmation answers. That event has `evaluated_permission` `ask`. A `session.status_idle` event's `stop_reason.event_ids` field can also list the id, but that event can come much later, or never.

        pattern: ^(sevt_|toolu_)[A-Za-z0-9_-]+$

      - `deny_message: optional string`

        Message providing context for a 'deny' decision.

      - `processed_at: optional string`

        Timestamp when the confirmation was processed. Omitted while the event is queued.

        format: date-time

      - `session_thread_id: optional string`

        Set by the server to the subagent thread this confirmation was routed to. Omitted when it was routed to the primary thread.

        pattern: ^sthr_(local_)?01[1-9A-HJ-NP-Za-km-z]{22}$

    - `BetaManagedAgentsBedrockUserCustomToolResultEvent object`

      Event sent by the client providing the result of a custom tool execution.

      - `type: "user.custom_tool_result"`

      - `id: string`

        Unique identifier for this event.

        pattern: ^sevt_(local_)?01[1-9A-HJ-NP-Za-km-z]{22}$

      - `custom_tool_use_id: string`

        The id of the `agent.custom_tool_use` event this result corresponds to. A `session.status_idle` event's `stop_reason.event_ids` field can also list the id, but that event can come much later, or never.

      - `sent_by: BetaManagedAgentsCallerIdentity or null`

        The caller that sent this event. Null when no sender was recorded.

      - `content: optional array of BetaManagedAgentsTextBlock or BetaManagedAgentsImageBlock or BetaManagedAgentsDocumentBlock or BetaManagedAgentsSearchResultBlock`

        The result content returned by the tool.

        - `BetaManagedAgentsTextBlock object`

          Regular text content.

        - `BetaManagedAgentsImageBlock object`

          Image content specified directly as base64 data or as a reference via a URL.

        - `BetaManagedAgentsDocumentBlock object`

          Document content, either specified directly as base64 data, as text, or as a reference via a URL.

        - `BetaManagedAgentsSearchResultBlock object`

          A block containing a web search result.

          - `type: "search_result"`

          - `citations: BetaManagedAgentsSearchResultCitations`

            Citation settings for this search result.

            - `enabled: boolean`

              Whether citations are enabled for this search result.

          - `content: array of BetaManagedAgentsSearchResultContent`

            Array of text content blocks from the search result.

            - `type: "text"`

            - `text: string`

              The text content.

              minLength: 1

          - `source: string`

            The URL source of the search result.

            minLength: 1

          - `title: string`

            The title of the search result.

            minLength: 1

      - `is_error: optional boolean`

        Whether the tool execution resulted in an error.

      - `processed_at: optional string`

        Timestamp when this result was processed. Omitted while the event is queued.

        format: date-time

      - `session_thread_id: optional string`

        Set by the server to the subagent thread this result was routed to. Omitted when it was routed to the primary thread.

        pattern: ^sthr_(local_)?01[1-9A-HJ-NP-Za-km-z]{22}$

    - `BetaManagedAgentsBedrockSystemMessageEvent object`

      A mid-conversation system message event. Carries system-role content that is appended to the session as a `role: "system"` turn.

      - `type: "system.message"`

      - `id: string`

        Unique identifier for this event.

        pattern: ^sevt_(local_)?01[1-9A-HJ-NP-Za-km-z]{22}$

      - `content: array of BetaManagedAgentsSystemContentBlock`

        System content blocks. Text-only.

        - `type: "text"`

        - `text: string`

          The text content.

          minLength: 1

      - `sent_by: BetaManagedAgentsCallerIdentity or null`

        The caller that sent this event. Null when no sender was recorded.

      - `processed_at: optional string`

        Timestamp when this system message was processed. Omitted while the event is queued.

        format: date-time

    - `BetaManagedAgentsBedrockUserMCPElicitationResponseEvent object`

      An answer to an `agent.mcp_elicitation`, as the service returns it. The event list holds only the answer that the service applied. The response to your send-events request holds this event for every answer, even for an answer that the service did not apply.

      - `type: "user.mcp_elicitation_response"`

      - `id: string`

        Unique identifier for this event.

        pattern: ^sevt_(local_)?01[1-9A-HJ-NP-Za-km-z]{22}$

      - `mcp_elicitation_id: string`

        The id of the `agent.mcp_elicitation` event that this answers.

        pattern: ^sevt_(local_)?01[1-9A-HJ-NP-Za-km-z]{22}$

      - `processed_at: string or null`

        Timestamp when the service applied the answer. Null until then, so it is always null in the response to your send-events request.

        format: date-time

      - `response: BetaManagedAgentsBedrockMCPElicitationResponse`

        The answer. More types can be added: if you read a type that you do not recognize, treat the elicitation as answered.

        - `BetaManagedAgentsBedrockMCPElicitationAccept object`

          Send this in any of three cases: your application has completed the consent (see the parameters of `user.mcp_elicitation_response`), the person has already given the same consent at a different link, or the person needs a new link. The service then makes the tool call again with the same input, and writes no second `agent.mcp_tool_use` event. If the tool is by then removed or disabled, or the `mcp_servers` entry of that name has changed, the service does not make the call, and the tool call ends with an error result. If the first call already changed something, that change can happen twice. `accept` does not show that the consent succeeded: only the MCP server knows that, and it can ask again with a new `agent.mcp_elicitation`.

          - `type: "accept"`

        - `BetaManagedAgentsBedrockMCPElicitationDecline object`

          The person said no. The tool call ends with an error result.

          - `type: "decline"`

        - `BetaManagedAgentsBedrockMCPElicitationCancel object`

          The person left without choosing. The tool call ends with an error result.

          - `type: "cancel"`

      - `sent_by: BetaManagedAgentsCallerIdentity or null`

        The caller that sent this event. Null when no sender was recorded.

      - `session_thread_id: string or null`

        The id of the child thread that waited. Null if the primary thread made the call. It can also be null in the response to your send-events request, for an answer that the service did not apply. This event is in the primary thread's stream.

        pattern: ^sthr_(local_)?01[1-9A-HJ-NP-Za-km-z]{22}$

### Example

```bash
curl https://bedrock.$AWS_REGION.amazonaws.com/anthropic/v1/sessions/$SESSION_ID/events \
    -H 'Content-Type: application/json' \
    -H 'anthropic-version: 2026-10-21' \
    -H 'anthropic-beta: managed-agents-2026-04-01' \
    --aws-sigv4 "aws:amz:$AWS_REGION:bedrock" \
    --user "$AWS_ACCESS_KEY_ID:$AWS_SECRET_ACCESS_KEY" \
    -H "x-amz-security-token: $AWS_SESSION_TOKEN" \
    -d '{
          "events": [
            {
              "content": [
                {
                  "text": "Summarize claim 2291.",
                  "type": "text"
                }
              ],
              "type": "user.message"
            }
          ]
        }'
```

#### Response (200)

```json
{
  "data": [
    {
      "id": "sevt_011CZkZGPp1iBcp4kaQSihUm",
      "content": [
        {
          "text": "Summarize claim 2291.",
          "type": "text"
        }
      ],
      "sent_by": {
        "arn": "arn:aws:iam::111122223333:role/ExampleRole",
        "role_id": "AROAEXAMPLEID",
        "type": "role_actor"
      },
      "type": "user.message",
      "processed_at": "2026-03-15T10:00:00Z"
    }
  ]
}
```

## Stream Events

**GET** `/anthropic/v1/sessions/{session_id}/events/stream`

Streams the session's events. The result of a built-in tool call can be a `user.tool_result` event or an `agent.tool_result` event, so handle both.

### Path parameters

- `session_id: string`

  Session ID to stream events from.

### Query parameters

- `"event_deltas[]": optional array of BetaManagedAgentsBedrockDeltaType`

  When set, this connection also receives streaming deltas (`event_start`, `event_delta`) while an event is being produced, before the event itself arrives. Deltas are best-effort; when the final event is produced it carries the complete content. A model request that ends early (an error or interrupt) produces no final event — its terminal `span.model_request_end` closes the preview. Accepts one or more event types to preview and may be repeated: `agent.message` streams `content_delta` fragments; `agent.thinking` is start-only — a signal that the agent has begun extended thinking, concluded by the `agent.thinking` event itself. Only previews of the requested event types are sent.

  - `"agent.message"`

  - `"agent.thinking"`

### Headers

- `"anthropic-version": optional string`

  The version of the Claude API you want to use.

  Read more about versioning and our version history [here](https://platform.claude.com/docs/en/api/versioning?sdk=http).

- `"anthropic-beta": optional array of AnthropicBeta`

  This endpoint is in beta: requests must send `managed-agents-2026-04-01` in this header.

  - `string`

  - `"computer-use-2024-10-22"`

  - `"computer-use-2025-01-24"`

  - `"output-128k-2025-02-19"`

  - `"mcp-client-2025-04-04"`

  - `"mcp-client-2025-11-20"`

  - `"dev-full-thinking-2025-05-14"`

  - `"interleaved-thinking-2025-05-14"`

  - `"code-execution-2025-05-22"`

  - `"context-1m-2025-08-07"`

  - `"context-management-2025-06-27"`

  - `"model-context-window-exceeded-2025-08-26"`

  - `"fast-mode-2026-02-01"`

  - `"output-300k-2026-03-24"`

  - `"user-profiles-2026-03-24"`

  - `"user-profiles-2026-08-18"`

  - `"user-profiles-2026-09-04"`

  - `"advisor-tool-2026-03-01"`

  - `"managed-agents-2026-04-01"`

  - `"dreaming-2026-04-21"`

  - `"thinking-token-count-2026-05-13"`

  - `"server-side-fallback-2026-06-01"`

  - `"server-side-fallback-2026-07-01"`

  - `"fallback-credit-2026-06-01"`

  - `"fallback-credit-2026-07-01"`

  - `"agent-memory-2026-07-22"`

  - `"mid-conversation-tool-changes-2026-07-01"`

  - `"compact-2026-01-12"`

  - `"computer-use-2025-11-24"`

  - `"mcp-tunnels-2026-06-22"`

  - `"structured-outputs-2025-11-13"`

  - `"task-budgets-2026-03-13"`

  - `"thinking-display-updates-2026-08-18"`

  - `"mid-conversation-output-config-2026-07-01"`

  - `"thinking-binding-controls-2026-08-01"`

  - `"mid-conversation-system-clear-at-2026-08-21"`

  - `"compact-2026-09-04"`

  - `"inline-tools-2026-09-15"`

  - `"mcp-client-2026-09-15"`

  - `"ce-plugins-2026-09-01"`

  - `"spend-limit-reads-2026-09-26"`

  - `"telemetry-destinations-2026-08-11"`

  - `"webhooks-2026-10-07"`

  - `"admin-user-sign-out-2026-10-08"`

  - `"message-threads-2026-08-12"`

  - `"analytics-usage-cost-2026-08-24"`

  - `"experimental-claude-tag-2026-10-21"`

  - `"admin-ip-allowlist-2026-10-22"`

  - `"ce-claude-code-managed-settings-2026-10-06"`

  - `"ce-connectors-2026-09-16"`

  - `"ce-project-tags-2026-10-09"`

  - `"efs-2026-10-01"`

  - `"google-managed-data-controls-2026-09-01"`

  - `"mcp-client-2026-11-21"`

  - `"platform-efs-attestation-2026-11-05"`

  - `"resumption-2026-10-08"`

  - `"thinking-display-titles-2026-12-01"`

  - `"user-profiles-billing-2026-10-01"`

### Returns

- `BetaManagedAgentsStreamBedrockSessionEvents = BetaManagedAgentsBedrockUserMessageEvent or BetaManagedAgentsBedrockUserInterruptEvent or BetaManagedAgentsBedrockUserToolConfirmationEvent or 36 more`

  Server-sent event in the session stream.

  - `BetaManagedAgentsBedrockUserMessageEvent object`

    A user message event in the session conversation.

    - `type: "user.message"`

    - `id: string`

      Unique identifier for this event.

      pattern: ^sevt_(local_)?01[1-9A-HJ-NP-Za-km-z]{22}$

    - `content: array of BetaManagedAgentsTextBlock or BetaManagedAgentsImageBlock or BetaManagedAgentsDocumentBlock or BetaManagedAgentsRedactedBlock`

      Array of content blocks comprising the user message.

      - `BetaManagedAgentsTextBlock object`

        Regular text content.

        - `type: "text"`

        - `text: string`

          The text content.

          minLength: 1

      - `BetaManagedAgentsImageBlock object`

        Image content specified directly as base64 data or as a reference via a URL.

        - `type: "image"`

        - `source: BetaManagedAgentsBase64ImageSource or BetaManagedAgentsURLImageSource or BetaManagedAgentsFileImageSource`

          The source of the image data.

          - `BetaManagedAgentsBase64ImageSource object`

            Base64-encoded image data.

            - `type: "base64"`

            - `data: string`

              Base64-encoded image data.

              minLength: 1

            - `media_type: string`

              MIME type of the image (e.g., "image/png", "image/jpeg", "image/gif", "image/webp").

              minLength: 1

          - `BetaManagedAgentsURLImageSource object`

            Image referenced by URL.

            - `type: "url"`

            - `url: string`

              URL of the image to fetch.

              minLength: 1

          - `BetaManagedAgentsFileImageSource object`

            Image referenced by file ID.

            - `type: "file"`

            - `file_id: string`

              ID of a previously uploaded file.

              minLength: 1

      - `BetaManagedAgentsDocumentBlock object`

        Document content, either specified directly as base64 data, as text, or as a reference via a URL.

        - `type: "document"`

        - `source: BetaManagedAgentsBase64DocumentSource or BetaManagedAgentsPlainTextDocumentSource or BetaManagedAgentsURLDocumentSource or BetaManagedAgentsFileDocumentSource`

          The source of the document data.

          - `BetaManagedAgentsBase64DocumentSource object`

            Base64-encoded document data.

            - `type: "base64"`

            - `data: string`

              Base64-encoded document data.

              minLength: 1

            - `media_type: string`

              MIME type of the document (e.g., "application/pdf").

              minLength: 1

          - `BetaManagedAgentsPlainTextDocumentSource object`

            Plain text document content.

            - `type: "text"`

            - `data: string`

              The plain text content.

              minLength: 1

            - `media_type: "text/plain"`

              MIME type of the text content. Must be "text/plain".

          - `BetaManagedAgentsURLDocumentSource object`

            Document referenced by URL.

            - `type: "url"`

            - `url: string`

              URL of the document to fetch.

              minLength: 1

          - `BetaManagedAgentsFileDocumentSource object`

            Document referenced by file ID.

            - `type: "file"`

            - `file_id: string`

              ID of a previously uploaded file.

              minLength: 1

        - `context: optional string or null`

          Additional context about the document for the model.

        - `title: optional string or null`

          The title of the document.

      - `BetaManagedAgentsRedactedBlock object`

        Placeholder for content withheld by Anthropic model policy.

        - `type: "redacted"`

    - `sent_by: BetaManagedAgentsCallerIdentity or null`

      The caller that sent this event. Null when no sender was recorded.

      - `BetaManagedAgentsPersonActor object`

        A person who signed in through an identity provider.

        - `type: "person_actor"`

        - `issuer: string`

          The person's identity provider.

          maxLength: 512

        - `subject: string`

          The person's subject at that identity provider.

          maxLength: 1024

      - `BetaManagedAgentsRoleActor object`

        An IAM role.

        - `type: "role_actor"`

        - `arn: string`

          The IAM role's ARN.

          maxLength: 768

        - `role_id: string`

          The IAM role's unique ID.

          maxLength: 128

      - `BetaManagedAgentsIAMUserActor object`

        An IAM user.

        - `type: "iam_user_actor"`

        - `arn: string`

          The IAM user's ARN at the time of the request. Renaming the user changes its ARN and not its ID.

          maxLength: 768

        - `iam_user_id: string`

          The IAM user's unique ID.

          maxLength: 128

      - `BetaManagedAgentsRootUserActor object`

        The root user of an AWS account.

        - `type: "root_user_actor"`

        - `arn: string`

          The root user's ARN.

          maxLength: 768

    - `processed_at: optional string`

      Timestamp when the agent finished processing this message. Omitted while the event is queued.

      format: date-time

  - `BetaManagedAgentsBedrockUserInterruptEvent object`

    An interrupt event that pauses agent execution and returns control to the user.

    - `type: "user.interrupt"`

    - `id: string`

      Unique identifier for this event.

      pattern: ^sevt_(local_)?01[1-9A-HJ-NP-Za-km-z]{22}$

    - `sent_by: BetaManagedAgentsCallerIdentity or null`

      The caller that sent this event. Null when no sender was recorded.

    - `processed_at: optional string`

      Timestamp when the interrupt was processed. Omitted while the event is queued.

      format: date-time

    - `session_thread_id: optional string`

      If absent, interrupts every non-archived thread in a multiagent session (or the primary alone in a single-agent session). If present, interrupts only the named thread.

      pattern: ^sthr_(local_)?01[1-9A-HJ-NP-Za-km-z]{22}$

  - `BetaManagedAgentsBedrockUserToolConfirmationEvent object`

    A tool confirmation event that approves or denies a pending tool execution.

    - `type: "user.tool_confirmation"`

    - `id: string`

      Unique identifier for this event.

      pattern: ^sevt_(local_)?01[1-9A-HJ-NP-Za-km-z]{22}$

    - `result: "allow" or "deny"`

      The confirmation result: 'allow' or 'deny'.

      - `"allow"`

      - `"deny"`

    - `sent_by: BetaManagedAgentsCallerIdentity or null`

      The caller that sent this event. Null when no sender was recorded.

    - `tool_use_id: string`

      The id of the `agent.tool_use`, `agent.mcp_tool_use` or `agent.custom_tool_use` event this confirmation answers. That event has `evaluated_permission` `ask`. A `session.status_idle` event's `stop_reason.event_ids` field can also list the id, but that event can come much later, or never.

      pattern: ^(sevt_|toolu_)[A-Za-z0-9_-]+$

    - `deny_message: optional string`

      Message providing context for a 'deny' decision.

    - `processed_at: optional string`

      Timestamp when the confirmation was processed. Omitted while the event is queued.

      format: date-time

    - `session_thread_id: optional string`

      Set by the server to the subagent thread this confirmation was routed to. Omitted when it was routed to the primary thread.

      pattern: ^sthr_(local_)?01[1-9A-HJ-NP-Za-km-z]{22}$

  - `BetaManagedAgentsBedrockUserCustomToolResultEvent object`

    Event sent by the client providing the result of a custom tool execution.

    - `type: "user.custom_tool_result"`

    - `id: string`

      Unique identifier for this event.

      pattern: ^sevt_(local_)?01[1-9A-HJ-NP-Za-km-z]{22}$

    - `custom_tool_use_id: string`

      The id of the `agent.custom_tool_use` event this result corresponds to. A `session.status_idle` event's `stop_reason.event_ids` field can also list the id, but that event can come much later, or never.

    - `sent_by: BetaManagedAgentsCallerIdentity or null`

      The caller that sent this event. Null when no sender was recorded.

    - `content: optional array of BetaManagedAgentsTextBlock or BetaManagedAgentsImageBlock or BetaManagedAgentsDocumentBlock or BetaManagedAgentsSearchResultBlock`

      The result content returned by the tool.

      - `BetaManagedAgentsTextBlock object`

        Regular text content.

      - `BetaManagedAgentsImageBlock object`

        Image content specified directly as base64 data or as a reference via a URL.

      - `BetaManagedAgentsDocumentBlock object`

        Document content, either specified directly as base64 data, as text, or as a reference via a URL.

      - `BetaManagedAgentsSearchResultBlock object`

        A block containing a web search result.

        - `type: "search_result"`

        - `citations: BetaManagedAgentsSearchResultCitations`

          Citation settings for this search result.

          - `enabled: boolean`

            Whether citations are enabled for this search result.

        - `content: array of BetaManagedAgentsSearchResultContent`

          Array of text content blocks from the search result.

          - `type: "text"`

          - `text: string`

            The text content.

            minLength: 1

        - `source: string`

          The URL source of the search result.

          minLength: 1

        - `title: string`

          The title of the search result.

          minLength: 1

    - `is_error: optional boolean`

      Whether the tool execution resulted in an error.

    - `processed_at: optional string`

      Timestamp when this result was processed. Omitted while the event is queued.

      format: date-time

    - `session_thread_id: optional string`

      Set by the server to the subagent thread this result was routed to. Omitted when it was routed to the primary thread.

      pattern: ^sthr_(local_)?01[1-9A-HJ-NP-Za-km-z]{22}$

  - `BetaManagedAgentsBedrockUserDefineOutcomeEvent object`

    A stored `user.define_outcome` event. It holds the server-generated `outcome_id` that the `span.outcome_evaluation_*` events reference. Amazon Bedrock does not support outcomes: a request that sends this event fails with a 400 error. When the error has details, `error.details.error_code` is `feature_unsupported_on_platform`.

    - `type: "user.define_outcome"`

    - `id: string`

      Unique identifier for this event.

      pattern: ^sevt_(local_)?01[1-9A-HJ-NP-Za-km-z]{22}$

    - `description: string`

      What the agent should produce. Copied from the input event.

    - `max_iterations: number or null`

      Evaluate-then-revise cycles before giving up. Null when the input event set none.

      format: int32

    - `outcome_id: string`

      Server-generated `outc_` ID for this outcome. Referenced by `span.outcome_evaluation_*` events and the session's `outcome_evaluations` list.

      pattern: ^outc_(local_)?01[1-9A-HJ-NP-Za-km-z]{22}$

    - `processed_at: string`

      The arrival time while the outcome waits, then the time the server processed the event.

      format: date-time

    - `rubric: BetaManagedAgentsFileRubric or BetaManagedAgentsTextRubric`

      How to grade the outcome.

      - `BetaManagedAgentsFileRubric object`

        Rubric referenced by a file uploaded via the Files API.

        - `type: "file"`

        - `file_id: string`

          ID of the rubric file.

      - `BetaManagedAgentsTextRubric object`

        Rubric content provided inline as text.

        - `type: "text"`

        - `content: string`

          Rubric content. Plain text or markdown — the grader treats it as freeform text.

    - `sent_by: BetaManagedAgentsCallerIdentity or null`

      The caller that sent this event. Null when no sender was recorded.

  - `BetaManagedAgentsUserToolResultEvent object`

    Event sent by the client providing the result of an agent-toolset tool execution. Only valid on `self_hosted` environments, where sandbox-routed tools are executed by the client rather than the server.

    - `type: "user.tool_result"`

    - `id: string`

      Unique identifier for this event.

    - `tool_use_id: string`

      The id of the `agent.tool_use` event this result corresponds to, which can be found in the last `session.status_idle` [event's](https://platform.claude.com/docs/en/api/beta/sessions/events/list?sdk=http#beta_managed_agents_session_requires_action.event_ids) `stop_reason.event_ids` field. If the session has `async_tools` enabled, the session may never enter the idle state, so watch for `agent.tool_use` events and not session status. Run a call only if its `evaluated_permission` is `allow`, or after a `user.tool_confirmation` allows it.

    - `content: optional array of BetaManagedAgentsTextBlock or BetaManagedAgentsImageBlock or BetaManagedAgentsDocumentBlock or BetaManagedAgentsSearchResultBlock`

      The result content returned by the tool.

      - `BetaManagedAgentsTextBlock object`

        Regular text content.

      - `BetaManagedAgentsImageBlock object`

        Image content specified directly as base64 data or as a reference via a URL.

      - `BetaManagedAgentsDocumentBlock object`

        Document content, either specified directly as base64 data, as text, or as a reference via a URL.

      - `BetaManagedAgentsSearchResultBlock object`

        A block containing a web search result.

    - `is_error: optional boolean or null`

      Whether the tool execution resulted in an error.

    - `processed_at: optional string or null`

      Timestamp when this result was processed.

      format: date-time

    - `session_thread_id: optional string or null`

      Set by the server to the subagent thread this result was routed to. Omitted when it was routed to the primary thread.

  - `BetaManagedAgentsBedrockSystemMessageEvent object`

    A mid-conversation system message event. Carries system-role content that is appended to the session as a `role: "system"` turn.

    - `type: "system.message"`

    - `id: string`

      Unique identifier for this event.

      pattern: ^sevt_(local_)?01[1-9A-HJ-NP-Za-km-z]{22}$

    - `content: array of BetaManagedAgentsSystemContentBlock`

      System content blocks. Text-only.

      - `type: "text"`

      - `text: string`

        The text content.

        minLength: 1

    - `sent_by: BetaManagedAgentsCallerIdentity or null`

      The caller that sent this event. Null when no sender was recorded.

    - `processed_at: optional string`

      Timestamp when this system message was processed. Omitted while the event is queued.

      format: date-time

  - `BetaManagedAgentsAgentCustomToolUseEvent object`

    Event emitted when the agent calls a custom tool. When `evaluated_permission` is present, act on it as soon as this event arrives, without waiting for `session.status_idle`: on `allow`, run the tool and send `user.custom_tool_result`; on `ask`, send `user.tool_confirmation`; on `deny`, do not run the tool. The session stays `running` while it has other work to do, so an idle event for this call can come much later, or never. When `evaluated_permission` is absent, no decision is shown and the server may have refused the call: run it only once a `session.status_idle` lists its id in `stop_reason.event_ids`, even if that takes a long time or never happens. In either case, the server can close a call before the client answers it, for example at an interrupt: a result for this event's id that the client did not send then appears on the thread that made the call. The call is then over: do not start the tool, stop it if it is running, and send nothing more for this id.

    - `type: "agent.custom_tool_use"`

    - `id: string`

      Unique identifier for this event.

    - `input: map[unknown]`

      Input parameters for the tool call.

    - `name: string`

      Name of the custom tool being called.

    - `processed_at: string`

      Timestamp when this tool use was processed.

      format: date-time

    - `evaluated_permission: optional BetaManagedAgentsAgentEvaluatedPermission`

      The server's permission decision for this call. allow: the call waits for the client to run the tool and send `user.custom_tool_result`. ask: the call waits for a `user.tool_confirmation` naming this event's id; if the client allows the call, it then runs the tool and sends `user.custom_tool_result` for the same id, and no new `agent.custom_tool_use` event comes for it. deny: the call is not for the client to run; the server closes it with an error result itself, and any result the client sends for this id has no effect. Can be absent, for example on events recorded before custom tools carried a permission policy. An absent value is not a decision, and the server may have refused the call: run such a call only once a `session.status_idle` lists its id in `stop_reason.event_ids`. If `evaluated_permission` is present, do not wait for an idle event.

      - `"allow"`

      - `"ask"`

      - `"deny"`

    - `evaluation: optional BetaManagedAgentsAgentToolEvaluation`

      Which resolved permission_policy produced evaluated_permission: always_allow, always_ask, or auto (with the server's per-invocation judgement). Absent when evaluated_permission is absent, and when the server refused the call before any policy applied (for example, the tool was removed from the session); such a refusal has evaluated_permission deny.

      - `BetaManagedAgentsAgentToolEvaluationAlwaysAllow object`

        The resolved permission_policy was always_allow; accompanies evaluated_permission "allow".

        - `type: "always_allow"`

      - `BetaManagedAgentsAgentToolEvaluationAlwaysAsk object`

        The resolved permission_policy was always_ask; accompanies evaluated_permission "ask".

        - `type: "always_ask"`

      - `BetaManagedAgentsAgentToolEvaluationAuto object`

        The resolved permission_policy was auto: the server judged this invocation individually.

        - `type: "auto"`

        - `evaluated_permission: BetaManagedAgentsAgentAutoEvaluatedPermission`

          The server's judgement for this invocation.

          - `BetaManagedAgentsAgentAutoEvaluatedPermissionAllow object`

            The server judged the invocation safe to execute without client approval.

            - `type: "allow"`

          - `BetaManagedAgentsAgentAutoEvaluatedPermissionAsk object`

            The server reached no judgement; the invocation is held for client approval.

            - `type: "ask"`

            - `reason_code: string`

              The judgement's grounds in registry-bound terms, for client branching and audit rather than end-user display. Open registry; currently "indeterminate" (no judgement was reached). Clients must tolerate values outside this set.

              maxLength: 64

          - `BetaManagedAgentsAgentAutoEvaluatedPermissionDeny object`

            The server judged the invocation high-risk, or reached no judgement and did not hold it for client approval (for example, because the organization is out of credits or has reached a spend limit): it is not executed, and an error tool result is appended in its place.

            - `type: "deny"`

            - `reason_code: string`

              The judgement's grounds in registry-bound terms. Open registry; currently "high_risk" (judged high-risk; the call does not run) and "indeterminate" (no judgement was reached; the call does not run). Clients must tolerate values outside this set.

              maxLength: 64

    - `session_thread_id: optional string or null`

      When set, this event was cross-posted from a subagent's thread to surface its custom tool use on the primary thread's stream. Empty on the thread's own events. Informational only: the server routes the matching `user.custom_tool_result` by `custom_tool_use_id`, so clients do not send it back.

  - `BetaManagedAgentsAgentMessageEvent object`

    An agent response event in the session conversation.

    - `type: "agent.message"`

    - `id: string`

      Unique identifier for this event.

    - `content: array of BetaManagedAgentsTextBlock or BetaManagedAgentsRedactedBlock`

      Array of text blocks comprising the agent response.

      - `BetaManagedAgentsTextBlock object`

        Regular text content.

      - `BetaManagedAgentsRedactedBlock object`

        Placeholder for content withheld by Anthropic model policy.

    - `processed_at: string`

      Timestamp when this response was generated.

      format: date-time

  - `BetaManagedAgentsAgentThinkingEvent object`

    Indicates the agent is making forward progress via extended thinking. A progress signal, not a content carrier.

    - `type: "agent.thinking"`

    - `id: string`

      Unique identifier for this event.

    - `processed_at: string`

      Timestamp when this thinking was produced.

      format: date-time

  - `BetaManagedAgentsAgentMCPToolUseEvent object`

    Event emitted when the agent invokes a tool provided by an MCP server.

    - `type: "agent.mcp_tool_use"`

    - `id: string`

      Unique identifier for this event.

    - `input: map[unknown]`

      Input parameters for the tool call.

    - `mcp_server_name: string`

      Name of the MCP server providing the tool.

    - `name: string`

      Name of the MCP tool being used.

    - `processed_at: string`

      Timestamp when this event was processed.

      format: date-time

    - `evaluated_permission: optional BetaManagedAgentsAgentEvaluatedPermission`

      The evaluated permission policy for this tool invocation.

    - `evaluation: optional BetaManagedAgentsAgentToolEvaluation`

      Which resolved permission_policy produced evaluated_permission: always_allow, always_ask, or auto (with the server's per-invocation judgement). Absent only when the server refused the call before any policy applied (for example, the named tool is not enabled in the session); such a refusal has evaluated_permission deny. An event recorded before this field existed reads as the arm its evaluated_permission implies (always_allow for allow, always_ask for ask).

    - `session_thread_id: optional string or null`

      When set, this event was cross-posted from a subagent's thread to surface its permission request on the primary thread's stream. Empty on the thread's own events. Informational only: the server routes the matching `user.tool_confirmation` by `tool_use_id`, so clients do not send it back.

  - `BetaManagedAgentsBedrockAgentMCPToolResultEvent object`

    Event representing the result of an MCP tool execution.

    - `type: "agent.mcp_tool_result"`

    - `id: string`

      Unique identifier for this event.

      pattern: ^sevt_(local_)?01[1-9A-HJ-NP-Za-km-z]{22}$

    - `content: array of BetaManagedAgentsTextBlock or BetaManagedAgentsImageBlock or BetaManagedAgentsDocumentBlock or BetaManagedAgentsSearchResultBlock`

      The result content returned by the tool.

      - `BetaManagedAgentsTextBlock object`

        Regular text content.

      - `BetaManagedAgentsImageBlock object`

        Image content specified directly as base64 data or as a reference via a URL.

      - `BetaManagedAgentsDocumentBlock object`

        Document content, either specified directly as base64 data, as text, or as a reference via a URL.

      - `BetaManagedAgentsSearchResultBlock object`

        A block containing a web search result.

    - `is_error: boolean`

      Whether the tool execution resulted in an error.

    - `mcp_tool_use_id: string`

      The id of the `agent.mcp_tool_use` event this result corresponds to.

      pattern: ^sevt_(local_)?01[1-9A-HJ-NP-Za-km-z]{22}$

    - `processed_at: string or null`

      Timestamp when this event was processed. Null while the result is queued.

      format: date-time

  - `BetaManagedAgentsAgentToolUseEvent object`

    Event emitted when the agent invokes a built-in agent tool.

    - `type: "agent.tool_use"`

    - `id: string`

      Unique identifier for this event.

    - `input: map[unknown]`

      Input parameters for the tool call.

    - `name: string`

      Name of the agent tool being used.

    - `processed_at: string`

      Timestamp when this event was processed.

      format: date-time

    - `evaluated_permission: optional BetaManagedAgentsAgentEvaluatedPermission`

      The evaluated permission policy for this tool invocation.

    - `evaluation: optional BetaManagedAgentsAgentToolEvaluation`

      Which resolved permission_policy produced evaluated_permission: always_allow, always_ask, or auto (with the server's per-invocation judgement). Absent only when the server refused the call before any policy applied (for example, the named tool is not enabled in the session); such a refusal has evaluated_permission deny. An event recorded before this field existed reads as the arm its evaluated_permission implies (always_allow for allow, always_ask for ask).

    - `session_thread_id: optional string or null`

      When set, this event was cross-posted from a subagent's thread to surface its permission request on the primary thread's stream. Empty on the thread's own events. Informational only: the server routes the matching `user.tool_confirmation` or `user.tool_result` by `tool_use_id`, so clients do not send it back.

  - `BetaManagedAgentsBedrockAgentToolResultEvent object`

    The result of a tool call that the service ran or ended itself, such as a memory tool call, or a built-in tool call that was interrupted or denied. A call that goes to the sandbox normally gets a `user.tool_result` event instead, even when the sandbox does not start or stops answering. Clients cannot send either event.

    - `type: "agent.tool_result"`

    - `id: string`

      Unique identifier for this event.

      pattern: ^sevt_(local_)?01[1-9A-HJ-NP-Za-km-z]{22}$

    - `content: array of BetaManagedAgentsTextBlock or BetaManagedAgentsImageBlock or BetaManagedAgentsDocumentBlock or BetaManagedAgentsSearchResultBlock`

      The result content returned by the tool.

      - `BetaManagedAgentsTextBlock object`

        Regular text content.

      - `BetaManagedAgentsImageBlock object`

        Image content specified directly as base64 data or as a reference via a URL.

      - `BetaManagedAgentsDocumentBlock object`

        Document content, either specified directly as base64 data, as text, or as a reference via a URL.

      - `BetaManagedAgentsSearchResultBlock object`

        A block containing a web search result.

    - `is_error: boolean`

      Whether the tool execution resulted in an error.

    - `processed_at: string or null`

      Timestamp when this event was processed. Null while the result is queued.

      format: date-time

    - `tool_use_id: string`

      The id of the `agent.tool_use` event this result corresponds to.

      pattern: ^sevt_(local_)?01[1-9A-HJ-NP-Za-km-z]{22}$

  - `BetaManagedAgentsAgentThreadMessageReceivedEvent object`

    Delivery event written to the target thread's input stream when an agent-to-agent message arrives.

    - `type: "agent.thread_message_received"`

    - `id: string`

      Unique identifier for this event.

    - `content: array of BetaManagedAgentsTextBlock or BetaManagedAgentsImageBlock or BetaManagedAgentsDocumentBlock or BetaManagedAgentsRedactedBlock`

      Message content blocks.

      - `BetaManagedAgentsTextBlock object`

        Regular text content.

      - `BetaManagedAgentsImageBlock object`

        Image content specified directly as base64 data or as a reference via a URL.

      - `BetaManagedAgentsDocumentBlock object`

        Document content, either specified directly as base64 data, as text, or as a reference via a URL.

      - `BetaManagedAgentsRedactedBlock object`

        Placeholder for content withheld by Anthropic model policy.

    - `from_session_thread_id: string`

      Public `sthr_` ID of the thread that sent the message.

    - `processed_at: string`

      Timestamp when the message was received.

      format: date-time

    - `from_agent_name: optional string or null`

      Name of the callable agent this message came from. Absent when received from the primary agent.

  - `BetaManagedAgentsAgentThreadMessageSentEvent object`

    Observability event emitted to the sender's output stream when an agent-to-agent message is sent.

    - `type: "agent.thread_message_sent"`

    - `id: string`

      Unique identifier for this event.

    - `content: array of BetaManagedAgentsTextBlock or BetaManagedAgentsImageBlock or BetaManagedAgentsDocumentBlock or BetaManagedAgentsRedactedBlock`

      Message content blocks.

      - `BetaManagedAgentsTextBlock object`

        Regular text content.

      - `BetaManagedAgentsImageBlock object`

        Image content specified directly as base64 data or as a reference via a URL.

      - `BetaManagedAgentsDocumentBlock object`

        Document content, either specified directly as base64 data, as text, or as a reference via a URL.

      - `BetaManagedAgentsRedactedBlock object`

        Placeholder for content withheld by Anthropic model policy.

    - `processed_at: string`

      Timestamp when the message was sent.

      format: date-time

    - `to_session_thread_id: string`

      Public `sthr_` ID of the thread the message was sent to.

    - `to_agent_name: optional string or null`

      Name of the callable agent this message was sent to. Absent when sent to the primary agent.

  - `BetaManagedAgentsAgentThreadContextCompactedEvent object`

    Indicates that context compaction (summarization) occurred during the session.

    - `type: "agent.thread_context_compacted"`

    - `id: string`

      Unique identifier for this event.

    - `processed_at: string`

      Timestamp when compaction was processed.

      format: date-time

  - `BetaManagedAgentsBedrockSessionErrorEvent object`

    An error event indicating a problem occurred during session execution.

    - `type: "session.error"`

    - `id: string`

      Unique identifier for this event.

      pattern: ^sevt_(local_)?01[1-9A-HJ-NP-Za-km-z]{22}$

    - `error: BetaManagedAgentsUnknownErrorObject or BetaManagedAgentsModelOverloadedErrorObject or BetaManagedAgentsModelRateLimitedErrorObject or 11 more`

      - `BetaManagedAgentsUnknownErrorObject object`

        An unknown or unexpected error occurred during session execution. A fallback variant; clients that don't recognize a new error code can match on `retry_status` and `message` alone.

        - `type: "unknown_error"`

        - `message: string`

          Human-readable error description.

        - `retry_status: BetaManagedAgentsRetryStatusRetrying or BetaManagedAgentsRetryStatusExhausted or BetaManagedAgentsRetryStatusTerminal`

          What the client should do next.

          - `BetaManagedAgentsRetryStatusRetrying object`

            The server is retrying automatically. Client should wait; the same error type may fire again as retrying, then once as exhausted when the retry budget runs out.

            - `type: "retrying"`

          - `BetaManagedAgentsRetryStatusExhausted object`

            This turn is dead and the session returns to idle. Client may send a new prompt. User messages that the agent has not yet read stay queued for a later turn. If the session has `async_tools` enabled, it can stay `running` with no time limit. The client can send a new prompt before it goes idle, which can end open tool calls. It can also go idle with `requires_action` if a tool call still waits on the client.

            - `type: "exhausted"`

          - `BetaManagedAgentsRetryStatusTerminal object`

            The session encountered a terminal error and will transition to `terminated` state.

            - `type: "terminal"`

      - `BetaManagedAgentsModelOverloadedErrorObject object`

        The model is currently overloaded. Emitted after automatic retries are exhausted.

        - `type: "model_overloaded_error"`

        - `message: string`

          Human-readable error description.

        - `retry_status: BetaManagedAgentsRetryStatusRetrying or BetaManagedAgentsRetryStatusExhausted or BetaManagedAgentsRetryStatusTerminal`

          What the client should do next.

          - `BetaManagedAgentsRetryStatusRetrying object`

            The server is retrying automatically. Client should wait; the same error type may fire again as retrying, then once as exhausted when the retry budget runs out.

          - `BetaManagedAgentsRetryStatusExhausted object`

            This turn is dead and the session returns to idle. Client may send a new prompt. User messages that the agent has not yet read stay queued for a later turn. If the session has `async_tools` enabled, it can stay `running` with no time limit. The client can send a new prompt before it goes idle, which can end open tool calls. It can also go idle with `requires_action` if a tool call still waits on the client.

          - `BetaManagedAgentsRetryStatusTerminal object`

            The session encountered a terminal error and will transition to `terminated` state.

      - `BetaManagedAgentsModelRateLimitedErrorObject object`

        The model request was rate-limited.

        - `type: "model_rate_limited_error"`

        - `message: string`

          Human-readable error description.

        - `retry_status: BetaManagedAgentsRetryStatusRetrying or BetaManagedAgentsRetryStatusExhausted or BetaManagedAgentsRetryStatusTerminal`

          What the client should do next.

          - `BetaManagedAgentsRetryStatusRetrying object`

            The server is retrying automatically. Client should wait; the same error type may fire again as retrying, then once as exhausted when the retry budget runs out.

          - `BetaManagedAgentsRetryStatusExhausted object`

            This turn is dead and the session returns to idle. Client may send a new prompt. User messages that the agent has not yet read stay queued for a later turn. If the session has `async_tools` enabled, it can stay `running` with no time limit. The client can send a new prompt before it goes idle, which can end open tool calls. It can also go idle with `requires_action` if a tool call still waits on the client.

          - `BetaManagedAgentsRetryStatusTerminal object`

            The session encountered a terminal error and will transition to `terminated` state.

      - `BetaManagedAgentsModelRequestFailedErrorObject object`

        A model request failed for a reason other than overload or rate-limiting.

        - `type: "model_request_failed_error"`

        - `message: string`

          Human-readable error description.

        - `retry_status: BetaManagedAgentsRetryStatusRetrying or BetaManagedAgentsRetryStatusExhausted or BetaManagedAgentsRetryStatusTerminal`

          What the client should do next.

          - `BetaManagedAgentsRetryStatusRetrying object`

            The server is retrying automatically. Client should wait; the same error type may fire again as retrying, then once as exhausted when the retry budget runs out.

          - `BetaManagedAgentsRetryStatusExhausted object`

            This turn is dead and the session returns to idle. Client may send a new prompt. User messages that the agent has not yet read stay queued for a later turn. If the session has `async_tools` enabled, it can stay `running` with no time limit. The client can send a new prompt before it goes idle, which can end open tool calls. It can also go idle with `requires_action` if a tool call still waits on the client.

          - `BetaManagedAgentsRetryStatusTerminal object`

            The session encountered a terminal error and will transition to `terminated` state.

      - `BetaManagedAgentsMCPConnectionFailedErrorObject object`

        Failed to connect to an MCP server.

        - `type: "mcp_connection_failed_error"`

        - `mcp_server_name: string`

          Name of the MCP server that failed to connect.

        - `message: string`

          Human-readable error description.

        - `retry_status: BetaManagedAgentsRetryStatusRetrying or BetaManagedAgentsRetryStatusExhausted or BetaManagedAgentsRetryStatusTerminal`

          What the client should do next.

          - `BetaManagedAgentsRetryStatusRetrying object`

            The server is retrying automatically. Client should wait; the same error type may fire again as retrying, then once as exhausted when the retry budget runs out.

          - `BetaManagedAgentsRetryStatusExhausted object`

            This turn is dead and the session returns to idle. Client may send a new prompt. User messages that the agent has not yet read stay queued for a later turn. If the session has `async_tools` enabled, it can stay `running` with no time limit. The client can send a new prompt before it goes idle, which can end open tool calls. It can also go idle with `requires_action` if a tool call still waits on the client.

          - `BetaManagedAgentsRetryStatusTerminal object`

            The session encountered a terminal error and will transition to `terminated` state.

      - `BetaManagedAgentsMCPAuthenticationFailedErrorObject object`

        Authentication to an MCP server failed.

        - `type: "mcp_authentication_failed_error"`

        - `mcp_server_name: string`

          Name of the MCP server that failed authentication.

        - `message: string`

          Human-readable error description.

        - `retry_status: BetaManagedAgentsRetryStatusRetrying or BetaManagedAgentsRetryStatusExhausted or BetaManagedAgentsRetryStatusTerminal`

          What the client should do next.

          - `BetaManagedAgentsRetryStatusRetrying object`

            The server is retrying automatically. Client should wait; the same error type may fire again as retrying, then once as exhausted when the retry budget runs out.

          - `BetaManagedAgentsRetryStatusExhausted object`

            This turn is dead and the session returns to idle. Client may send a new prompt. User messages that the agent has not yet read stay queued for a later turn. If the session has `async_tools` enabled, it can stay `running` with no time limit. The client can send a new prompt before it goes idle, which can end open tool calls. It can also go idle with `requires_action` if a tool call still waits on the client.

          - `BetaManagedAgentsRetryStatusTerminal object`

            The session encountered a terminal error and will transition to `terminated` state.

      - `BetaManagedAgentsToolUseLimitReachedErrorObject object`

        The turn stopped at one of two limits on tool use, not because a request failed. One limit is on tool-use rounds (one model response that calls tools, plus running those tools, is one round). The other is on model responses in a row that each request a single tool call and are cut off by the model's output or context limit before the call is complete. None of those calls runs. `message` states the limit that applied. The thread goes idle with `stop_reason: retries_exhausted` (a child thread then terminates); the next `user.message` starts a new turn. If the session has `async_tools` enabled, the thread can stay `running` first. It can also go idle with `requires_action`, without terminating, if a tool call still waits on the client.

        - `type: "tool_use_limit_reached_error"`

        - `message: string`

          Human-readable error description.

        - `retry_status: BetaManagedAgentsRetryStatusRetrying or BetaManagedAgentsRetryStatusExhausted or BetaManagedAgentsRetryStatusTerminal`

          What the client should do next.

          - `BetaManagedAgentsRetryStatusRetrying object`

            The server is retrying automatically. Client should wait; the same error type may fire again as retrying, then once as exhausted when the retry budget runs out.

          - `BetaManagedAgentsRetryStatusExhausted object`

            This turn is dead and the session returns to idle. Client may send a new prompt. User messages that the agent has not yet read stay queued for a later turn. If the session has `async_tools` enabled, it can stay `running` with no time limit. The client can send a new prompt before it goes idle, which can end open tool calls. It can also go idle with `requires_action` if a tool call still waits on the client.

          - `BetaManagedAgentsRetryStatusTerminal object`

            The session encountered a terminal error and will transition to `terminated` state.

      - `BetaManagedAgentsCompactionLimitReachedErrorObject object`

        The turn stopped because the context was compacted the maximum number of times in a row without the model producing a message or a tool call, not because a request failed. The thread goes idle with `stop_reason: retries_exhausted` (a child thread then terminates); the next `user.message` starts a new turn. If the session has `async_tools` enabled, the thread can stay `running` first. It can also go idle with `requires_action`, without terminating, if a tool call still waits on the client.

        - `type: "compaction_limit_reached_error"`

        - `message: string`

          Human-readable error description.

        - `retry_status: BetaManagedAgentsRetryStatusRetrying or BetaManagedAgentsRetryStatusExhausted or BetaManagedAgentsRetryStatusTerminal`

          What the client should do next.

          - `BetaManagedAgentsRetryStatusRetrying object`

            The server is retrying automatically. Client should wait; the same error type may fire again as retrying, then once as exhausted when the retry budget runs out.

          - `BetaManagedAgentsRetryStatusExhausted object`

            This turn is dead and the session returns to idle. Client may send a new prompt. User messages that the agent has not yet read stay queued for a later turn. If the session has `async_tools` enabled, it can stay `running` with no time limit. The client can send a new prompt before it goes idle, which can end open tool calls. It can also go idle with `requires_action` if a tool call still waits on the client.

          - `BetaManagedAgentsRetryStatusTerminal object`

            The session encountered a terminal error and will transition to `terminated` state.

      - `BetaManagedAgentsS3AccessDeniedErrorObject object`

        S3 refused the sandbox's execution role, or the bucket does not belong to the account that created the session. No tool runs in the sandbox until it starts successfully.

        - `type: "s3_access_denied_error"`

        - `message: string`

          Human-readable error description.

        - `path: string or null`

          The `mount_path` of the entry that failed. Null when it could not be identified.

        - `retry_status: BetaManagedAgentsRetryStatusRetrying or BetaManagedAgentsRetryStatusExhausted or BetaManagedAgentsRetryStatusTerminal`

          What the client should do next. Always `exhausted`. Fix the cause before trying again. This error can end a running turn with the stop reason `retries_exhausted`. To retry, send a new message, which tries the mounts and copies again. Messages the session already accepted are kept, so do not send them again. If the session is already idle, it keeps its stop reason, and no `session.status_idle` event follows.

          - `BetaManagedAgentsRetryStatusRetrying object`

            The server is retrying automatically. Client should wait; the same error type may fire again as retrying, then once as exhausted when the retry budget runs out.

          - `BetaManagedAgentsRetryStatusExhausted object`

            This turn is dead and the session returns to idle. Client may send a new prompt. User messages that the agent has not yet read stay queued for a later turn. If the session has `async_tools` enabled, it can stay `running` with no time limit. The client can send a new prompt before it goes idle, which can end open tool calls. It can also go idle with `requires_action` if a tool call still waits on the client.

          - `BetaManagedAgentsRetryStatusTerminal object`

            The session encountered a terminal error and will transition to `terminated` state.

      - `BetaManagedAgentsS3NotFoundErrorObject object`

        The bucket of a mount, or the object of a copy, does not exist. No tool runs in the sandbox until it starts successfully.

        - `type: "s3_not_found_error"`

        - `message: string`

          Human-readable error description.

        - `path: string or null`

          The `mount_path` of the entry that failed. Null when it could not be identified.

        - `retry_status: BetaManagedAgentsRetryStatusRetrying or BetaManagedAgentsRetryStatusExhausted or BetaManagedAgentsRetryStatusTerminal`

          What the client should do next. Always `exhausted`. Fix the cause before trying again. This error can end a running turn with the stop reason `retries_exhausted`. To retry, send a new message, which tries the mounts and copies again. Messages the session already accepted are kept, so do not send them again. If the session is already idle, it keeps its stop reason, and no `session.status_idle` event follows.

          - `BetaManagedAgentsRetryStatusRetrying object`

            The server is retrying automatically. Client should wait; the same error type may fire again as retrying, then once as exhausted when the retry budget runs out.

          - `BetaManagedAgentsRetryStatusExhausted object`

            This turn is dead and the session returns to idle. Client may send a new prompt. User messages that the agent has not yet read stay queued for a later turn. If the session has `async_tools` enabled, it can stay `running` with no time limit. The client can send a new prompt before it goes idle, which can end open tool calls. It can also go idle with `requires_action` if a tool call still waits on the client.

          - `BetaManagedAgentsRetryStatusTerminal object`

            The session encountered a terminal error and will transition to `terminated` state.

      - `BetaManagedAgentsS3MountErrorObject object`

        A mount failed, and no more specific error type describes the cause. It can also be sent, with a null `path`, when the sandbox is not ready in time. No tool runs in the sandbox until it starts successfully.

        - `type: "s3_mount_error"`

        - `message: string`

          Human-readable error description.

        - `path: string or null`

          The `mount_path` of the entry that failed. Null when it could not be identified.

        - `retry_status: BetaManagedAgentsRetryStatusRetrying or BetaManagedAgentsRetryStatusExhausted or BetaManagedAgentsRetryStatusTerminal`

          What the client should do next. Always `exhausted`. Fix the cause, if there is one, before trying again. This error can end a running turn with the stop reason `retries_exhausted`. To retry, send a new message, which tries the mounts and copies again. Messages the session already accepted are kept, so do not send them again. If the session is already idle, it keeps its stop reason, and no `session.status_idle` event follows. If the sandbox stopped while a tool call was running and the retry fails too, create a new session.

          - `BetaManagedAgentsRetryStatusRetrying object`

            The server is retrying automatically. Client should wait; the same error type may fire again as retrying, then once as exhausted when the retry budget runs out.

          - `BetaManagedAgentsRetryStatusExhausted object`

            This turn is dead and the session returns to idle. Client may send a new prompt. User messages that the agent has not yet read stay queued for a later turn. If the session has `async_tools` enabled, it can stay `running` with no time limit. The client can send a new prompt before it goes idle, which can end open tool calls. It can also go idle with `requires_action` if a tool call still waits on the client.

          - `BetaManagedAgentsRetryStatusTerminal object`

            The session encountered a terminal error and will transition to `terminated` state.

      - `BetaManagedAgentsS3CopyErrorObject object`

        A copy failed, and no more specific error type describes the cause. An object over the `s3_object` size limits is one such cause. No tool runs in the sandbox until it starts successfully.

        - `type: "s3_copy_error"`

        - `message: string`

          Human-readable error description.

        - `path: string or null`

          The `mount_path` of the entry that failed. Null when it could not be identified.

        - `retry_status: BetaManagedAgentsRetryStatusRetrying or BetaManagedAgentsRetryStatusExhausted or BetaManagedAgentsRetryStatusTerminal`

          What the client should do next. Always `exhausted`. Fix the cause before trying again. This error can end a running turn with the stop reason `retries_exhausted`. To retry, send a new message, which tries the mounts and copies again. Messages the session already accepted are kept, so do not send them again. If the session is already idle, it keeps its stop reason, and no `session.status_idle` event follows.

          - `BetaManagedAgentsRetryStatusRetrying object`

            The server is retrying automatically. Client should wait; the same error type may fire again as retrying, then once as exhausted when the retry budget runs out.

          - `BetaManagedAgentsRetryStatusExhausted object`

            This turn is dead and the session returns to idle. Client may send a new prompt. User messages that the agent has not yet read stay queued for a later turn. If the session has `async_tools` enabled, it can stay `running` with no time limit. The client can send a new prompt before it goes idle, which can end open tool calls. It can also go idle with `requires_action` if a tool call still waits on the client.

          - `BetaManagedAgentsRetryStatusTerminal object`

            The session encountered a terminal error and will transition to `terminated` state.

      - `BetaManagedAgentsMountPathConflictErrorObject object`

        The `mount_path` of an `s3_mount` or `s3_object` is at, above, or under a mount the sandbox already holds. An `s3_object` under storage kept for this session alone, such as AgentCore session storage, is not a conflict. A retry cannot clear the conflict: create a new session with another path, or change the sandbox.

        - `type: "mount_path_conflict_error"`

        - `message: string`

          Human-readable error description.

        - `path: string or null`

          The `mount_path` of the entry that failed. Null when it could not be identified.

        - `retry_status: BetaManagedAgentsRetryStatusRetrying or BetaManagedAgentsRetryStatusExhausted or BetaManagedAgentsRetryStatusTerminal`

          What the client should do next. Always `exhausted`. Create a new session with another path, or change the sandbox. This error can end a running turn with the stop reason `retries_exhausted`. If the session is already idle, it keeps its stop reason, and no `session.status_idle` event follows.

          - `BetaManagedAgentsRetryStatusRetrying object`

            The server is retrying automatically. Client should wait; the same error type may fire again as retrying, then once as exhausted when the retry budget runs out.

          - `BetaManagedAgentsRetryStatusExhausted object`

            This turn is dead and the session returns to idle. Client may send a new prompt. User messages that the agent has not yet read stay queued for a later turn. If the session has `async_tools` enabled, it can stay `running` with no time limit. The client can send a new prompt before it goes idle, which can end open tool calls. It can also go idle with `requires_action` if a tool call still waits on the client.

          - `BetaManagedAgentsRetryStatusTerminal object`

            The session encountered a terminal error and will transition to `terminated` state.

      - `BetaManagedAgentsWorkingDirectoryErrorObject object`

        `working_directory` does not exist, and the user the session's tools run as may not create it. A retry cannot clear it: create a new session with another path, or change the sandbox.

        - `type: "working_directory_error"`

        - `message: string`

          Human-readable error description.

        - `path: string or null`

          The session's `working_directory`. Null when it could not be identified.

        - `retry_status: BetaManagedAgentsRetryStatusRetrying or BetaManagedAgentsRetryStatusExhausted or BetaManagedAgentsRetryStatusTerminal`

          What the client should do next. Always `exhausted`. Create a new session with another path, or change the sandbox. This error can end a running turn with the stop reason `retries_exhausted`. If the session is already idle, it keeps its stop reason, and no `session.status_idle` event follows.

          - `BetaManagedAgentsRetryStatusRetrying object`

            The server is retrying automatically. Client should wait; the same error type may fire again as retrying, then once as exhausted when the retry budget runs out.

          - `BetaManagedAgentsRetryStatusExhausted object`

            This turn is dead and the session returns to idle. Client may send a new prompt. User messages that the agent has not yet read stay queued for a later turn. If the session has `async_tools` enabled, it can stay `running` with no time limit. The client can send a new prompt before it goes idle, which can end open tool calls. It can also go idle with `requires_action` if a tool call still waits on the client.

          - `BetaManagedAgentsRetryStatusTerminal object`

            The session encountered a terminal error and will transition to `terminated` state.

    - `processed_at: string`

      Timestamp when the error occurred.

      format: date-time

  - `BetaManagedAgentsSessionStatusRescheduledEvent object`

    Indicates the session is recovering from an error state and is rescheduled for execution.

    - `type: "session.status_rescheduled"`

    - `id: string`

      Unique identifier for this event.

    - `processed_at: string`

      Timestamp of status change.

      format: date-time

  - `BetaManagedAgentsSessionStatusRunningEvent object`

    Indicates the session is actively running and the agent is working.

    - `type: "session.status_running"`

    - `id: string`

      Unique identifier for this event.

    - `processed_at: string`

      Timestamp of status change.

      format: date-time

  - `BetaManagedAgentsSessionStatusIdleEvent object`

    Indicates the agent has paused and is awaiting user input.

    - `type: "session.status_idle"`

    - `id: string`

      Unique identifier for this event.

    - `processed_at: string`

      Timestamp of status change.

      format: date-time

    - `stop_details: BetaManagedAgentsSessionRefusalStopDetails or null`

      Structured information about why the session stopped. `null` when there is nothing more to report.

      - `type: "refusal"`

      - `category: "cyber" or "bio" or "frontier_llm" or 3 more or null`

        The policy category that triggered the refusal, or `null` when there is no named category. New values can be added over time.

        - `"cyber"`

        - `"bio"`

        - `"frontier_llm"`

        - `"reasoning_extraction"`

        - `"general_harms"`

        - `"cryptanalysis"`

      - `explanation: string or null`

        Human-readable explanation of the refusal, or `null` when none is available. The wording can change, so do not parse it.

    - `stop_reason: BetaManagedAgentsSessionEndTurn or BetaManagedAgentsSessionRequiresAction or BetaManagedAgentsSessionRetriesExhausted or 2 more`

      - `BetaManagedAgentsSessionEndTurn object`

        The agent completed its turn naturally and is ready for the next user message.

        - `type: "end_turn"`

      - `BetaManagedAgentsSessionRequiresAction object`

        The agent is idle waiting on one or more blocking user-input events (tool confirmation, custom tool result, etc.). Resolving all of them transitions the session back to running. If the session has `async_tools` enabled, it can also go back to running after some of them are resolved, after an accepted `user.message`, or with no input from the client.

        - `type: "requires_action"`

        - `event_ids: array of string`

          The ids of events the agent is blocked on. Resolving fewer than all re-emits `session.status_idle` with the remainder. If the session has `async_tools` enabled, it can go to `running` first, and the next idle event can list other ids. Several idle events can list the same id, so execute each call only once.

      - `BetaManagedAgentsSessionRetriesExhausted object`

        The turn ended because repeated errors exhausted the retry budget or an error escalated to `retry_status: 'exhausted'`.

        - `type: "retries_exhausted"`

      - `BetaManagedAgentsSessionBudgetReached object`

        The agent stopped because the session's tracked list cost reached its budget, or because its usage includes a model with no list price (which the budget cannot measure). Raise the budget to continue — or, if raising is rejected because a model has no list price, remove the budget.

        - `type: "budget_reached"`

      - `BetaManagedAgentsSessionRefusal object`

        The turn ended because the model's response was refused, for example by a safety classifier.

        - `type: "refusal"`

  - `BetaManagedAgentsSessionStatusTerminatedEvent object`

    Indicates the session has terminated, either due to an error or completion.

    - `type: "session.status_terminated"`

    - `id: string`

      Unique identifier for this event.

    - `processed_at: string`

      Timestamp of status change.

      format: date-time

  - `BetaManagedAgentsSessionThreadCreatedEvent object`

    Emitted when a child thread is created. Written to the parent thread's output stream so clients observing the session see child creation.

    - `type: "session.thread_created"`

    - `id: string`

      Unique identifier for this event.

    - `agent_name: string`

      Name of the callable agent the thread runs.

    - `processed_at: string`

      Timestamp when the thread was created.

      format: date-time

    - `session_thread_id: string`

      Public `sthr_` ID of the newly created thread.

    - `workflow_run_id: string or null`

      Identifier of the workflow run that created the thread, or `null` for any other thread.

  - `BetaManagedAgentsSessionThreadStatusRunningEvent object`

    A session thread has begun executing. Emitted on the thread's own stream and cross-posted to the primary stream for child threads.

    - `type: "session.thread_status_running"`

    - `id: string`

      Unique identifier for this event.

    - `agent_name: string`

      Name of the agent the thread runs.

    - `processed_at: string`

      Timestamp of the status transition.

      format: date-time

    - `session_thread_id: string`

      Public sthr_ ID of the thread that started running.

  - `BetaManagedAgentsSessionThreadStatusIdleEvent object`

    A session thread has yielded and is awaiting input. Emitted on the thread's own stream and cross-posted to the primary stream for child threads.

    - `type: "session.thread_status_idle"`

    - `id: string`

      Unique identifier for this event.

    - `agent_name: string`

      Name of the agent the thread runs.

    - `processed_at: string`

      Timestamp of the status transition.

      format: date-time

    - `session_thread_id: string`

      Public sthr_ ID of the thread that went idle.

    - `stop_details: BetaManagedAgentsSessionRefusalStopDetails or null`

      Structured information about why the thread stopped. `null` when there is nothing more to report.

    - `stop_reason: BetaManagedAgentsSessionEndTurn or BetaManagedAgentsSessionRequiresAction or BetaManagedAgentsSessionRetriesExhausted or 2 more`

      - `BetaManagedAgentsSessionEndTurn object`

        The agent completed its turn naturally and is ready for the next user message.

      - `BetaManagedAgentsSessionRequiresAction object`

        The agent is idle waiting on one or more blocking user-input events (tool confirmation, custom tool result, etc.). Resolving all of them transitions the session back to running. If the session has `async_tools` enabled, it can also go back to running after some of them are resolved, after an accepted `user.message`, or with no input from the client.

      - `BetaManagedAgentsSessionRetriesExhausted object`

        The turn ended because repeated errors exhausted the retry budget or an error escalated to `retry_status: 'exhausted'`.

      - `BetaManagedAgentsSessionBudgetReached object`

        The agent stopped because the session's tracked list cost reached its budget, or because its usage includes a model with no list price (which the budget cannot measure). Raise the budget to continue — or, if raising is rejected because a model has no list price, remove the budget.

      - `BetaManagedAgentsSessionRefusal object`

        The turn ended because the model's response was refused, for example by a safety classifier.

  - `BetaManagedAgentsSessionThreadStatusTerminatedEvent object`

    A session thread has terminated and will accept no further input. Emitted on the thread's own stream and cross-posted to the primary stream for child threads.

    - `type: "session.thread_status_terminated"`

    - `id: string`

      Unique identifier for this event.

    - `agent_name: string`

      Name of the agent the thread runs.

    - `processed_at: string`

      Timestamp of the status transition.

      format: date-time

    - `session_thread_id: string`

      Public sthr_ ID of the thread that terminated.

  - `BetaManagedAgentsSessionThreadStatusRescheduledEvent object`

    A session thread hit a transient error and is retrying automatically. Emitted on the thread's own stream and cross-posted to the primary stream for child threads.

    - `type: "session.thread_status_rescheduled"`

    - `id: string`

      Unique identifier for this event.

    - `agent_name: string`

      Name of the agent the thread runs.

    - `processed_at: string`

      Timestamp of the status transition.

      format: date-time

    - `session_thread_id: string`

      Public sthr_ ID of the thread that is retrying.

  - `BetaManagedAgentsBedrockSessionUpdatedEvent object`

    Emitted when a session update changed at least one field. The new configuration applies from the next turn.

    - `type: "session.updated"`

    - `id: string`

      Unique identifier for this event.

      pattern: ^sevt_(local_)?01[1-9A-HJ-NP-Za-km-z]{22}$

    - `processed_at: string`

      Timestamp when the update was applied.

      format: date-time

    - `sent_by: BetaManagedAgentsCallerIdentity or null`

      The caller that made the update. Null when none was recorded.

    - `agent: optional BetaManagedAgentsBedrockSessionAgent`

      The session's effective agent configuration after the update. Present only when the update changed `agent` (tools or mcp_servers); when present it is the full materialised snapshot, not a diff.

      - `type: "agent"`

      - `id: string`

        Unique identifier of the agent.

      - `description: string or null`

        Description of what the agent does. Null if unset.

      - `mcp_servers: array of BetaManagedAgentsGatewayMCPServer`

        MCP servers the agent connects to.

        - `BetaManagedAgentsAWSAgentCoreGatewayMCPServer object`

          MCP server connection through an Amazon Bedrock AgentCore gateway as returned in API responses.

          - `type: "aws_agentcore_gateway"`

          - `gateway_arn: string`

            ARN of the gateway.

          - `name: string`

            Unique name of this server, referenced by mcp_toolset configurations.

      - `model: BetaManagedAgentsModelConfig`

        Model the agent uses.

        - `id: BetaManagedAgentsModel`

          The model that will power your agent.

          See [models](https://docs.anthropic.com/en/docs/models-overview) for additional details and options.

          - `"claude-opus-5-6"`

            Powerful intelligence for coding, knowledge work, and long-running agents

          - `"claude-sonnet-5-6"`

            Efficient model for coding and agents

          - `"claude-fable-5-2"`

            Built for the most ambitious work in coding, enterprise workflows, and the sciences

          - `"claude-haiku-5-5"`

            Fastest model for high-volume, real-time tasks

          - `"claude-sonnet-5-5"`

            Efficient model for coding and agents

          - `"claude-opus-5-5"`

            Powerful intelligence for coding, knowledge work, and long-running agents

          - `"claude-fable-5-1"`

            Frontier intelligence for ambitious tasks across coding, scientific discovery, and enterprise workflows

          - `"claude-sonnet-5"`

            Efficient model for coding and agents

          - `"claude-fable-5"`

            Next generation of intelligence for the hardest knowledge work and coding problems

          - `"claude-opus-5"`

            Powerful intelligence for long-running agents and coding

          - `"claude-opus-4-8"`

            Powerful intelligence for long-running agents and coding

          - `"claude-opus-4-7"`

            Powerful intelligence for long-running agents and coding

          - `"claude-opus-4-6"`

            Powerful intelligence for long-running agents and coding

          - `"claude-sonnet-4-6"`

            Best combination of speed and intelligence

          - `"claude-haiku-4-5"`

          - `"claude-haiku-4-5-20251001"`

          - `"claude-opus-4-5"`

            **Deprecated**: Will reach end-of-life on January 22, 2027. Please migrate to claude-opus-5-5. Visit https://docs.anthropic.com/en/docs/resources/model-deprecations for more information.

            Powerful intelligence for long-running agents and coding

          - `"claude-opus-4-5-20251101"`

            **Deprecated**: Will reach end-of-life on January 22, 2027. Please migrate to claude-opus-5-5. Visit https://docs.anthropic.com/en/docs/resources/model-deprecations for more information.

            Powerful intelligence for long-running agents and coding

          - `string`

        - `effort: optional BetaManagedAgentsEffortLow or BetaManagedAgentsEffortMedium or BetaManagedAgentsEffortHigh or 2 more`

          How hard Claude works on each inference call. One of `low`, `medium`, `high`, `xhigh`, `max`. Always present; resolved to the per-model default at save time when not supplied.

          - `BetaManagedAgentsEffortLow object`

            Low effort. Favors latency over reasoning depth.

            - `type: "low"`

          - `BetaManagedAgentsEffortMedium object`

            Medium effort. Balances latency and reasoning depth.

            - `type: "medium"`

          - `BetaManagedAgentsEffortHigh object`

            High effort. Favors reasoning depth.

            - `type: "high"`

          - `BetaManagedAgentsEffortXHigh object`

            Extra-high effort. Not all models accept this level.

            - `type: "xhigh"`

          - `BetaManagedAgentsEffortMax object`

            Maximum effort. Favors reasoning depth over latency.

            - `type: "max"`

        - `inference_geo: optional string`

          Geographic region for model inference. When unset, requests fall through to the workspace's default_inference_geo.

        - `speed: optional "standard" or "fast"`

          Inference speed mode. `fast` provides significantly faster output token generation at premium pricing. Defaults to `standard`. Not all models support `fast`; invalid combinations are rejected at create time.

          - `"standard"`

          - `"fast"`

      - `multiagent: BetaManagedAgentsBedrockSessionMultiagent or null`

        Resolved multiagent orchestration configuration. Null when the agent is single-threaded.

        - `BetaManagedAgentsBedrockSessionMultiagentCoordinator object`

          Resolved coordinator topology with full agent definitions for each roster member.

          - `type: "coordinator"`

          - `agents: array of BetaManagedAgentsBedrockSessionRosterEntry`

            Full `agent` definitions the coordinator may spawn as session threads.

            - `BetaManagedAgentsBedrockSessionThreadAgent object`

              Resolved `agent` definition for a single `session_thread` on Amazon Bedrock. Snapshot of the agent at thread creation time. The multiagent roster is not repeated here; read it from the session's `agent`.

              - `type: "agent"`

              - `id: string`

                Unique identifier of the agent.

              - `description: string or null`

                Description of what the agent does. Null if unset.

              - `mcp_servers: array of BetaManagedAgentsGatewayMCPServer`

                MCP servers the agent connects to.

                - `BetaManagedAgentsAWSAgentCoreGatewayMCPServer object`

                  MCP server connection through an Amazon Bedrock AgentCore gateway as returned in API responses.

              - `model: BetaManagedAgentsModelConfig`

                Model the agent uses.

              - `name: string`

                Human-readable name of the agent.

              - `skills: array of BetaManagedAgentsSandboxSkill`

                Folders of skills available to the agent, with `{session_id}` filled in.

                - `BetaManagedAgentsSandboxPathSkill object`

                  A folder in the session's sandbox that contains skills, as returned in API responses.

                  - `type: "sandbox_path"`

                  - `path: string`

                    Absolute path of the folder.

                - `BetaManagedAgentsS3MountSkill object`

                  An S3 folder that contains skills, as returned in API responses.

                  - `type: "s3_mount"`

                  - `mount_path: string`

                    Where the folder is mounted in the sandbox.

                  - `region: string`

                    AWS Region of the bucket.

                  - `s3_uri: string`

                    The S3 folder, with exactly one trailing `/`. `{session_id}` is returned as written.

              - `system: string or null`

                System prompt. Null if unset.

              - `tools: array of BetaManagedAgentsBedrockAgentTool`

                Tool configurations available to the agent.

                - `BetaManagedAgentsAgentToolset20260401 object`

                  - `type: "agent_toolset_20260401"`

                  - `configs: array of BetaManagedAgentsAgentToolConfig`

                    - `BetaManagedAgentsBashToolConfig object`

                      Configuration for the bash tool.

                      - `type: "bash"`

                      - `enabled: boolean`

                      - `name: "bash"`

                      - `permission_policy: BetaManagedAgentsAlwaysAllowPolicy or BetaManagedAgentsAlwaysAskPolicy or BetaManagedAgentsAutoPolicy`

                        Permission policy for tool execution.

                        - `BetaManagedAgentsAlwaysAllowPolicy object`

                          Tool calls are automatically approved without user confirmation.

                          - `type: "always_allow"`

                        - `BetaManagedAgentsAlwaysAskPolicy object`

                          Tool calls require user confirmation before execution.

                          - `type: "always_ask"`

                        - `BetaManagedAgentsAutoPolicy object`

                          The server decides each tool call individually: it judges, from the tool, its input, and the session content so far, whether the call is safe to execute or high-risk, and evaluates it to allow when judged safe and to deny when judged high-risk. A call the server cannot reach a judgement on evaluates to ask, or for some causes to deny, for example when the organization is out of credits or has reached a spend limit.

                          - `type: "auto"`

                    - `BetaManagedAgentsEditToolConfig object`

                      Configuration for the edit tool.

                      - `type: "edit"`

                      - `enabled: boolean`

                      - `name: "edit"`

                      - `permission_policy: BetaManagedAgentsAlwaysAllowPolicy or BetaManagedAgentsAlwaysAskPolicy or BetaManagedAgentsAutoPolicy`

                        Permission policy for tool execution.

                        - `BetaManagedAgentsAlwaysAllowPolicy object`

                          Tool calls are automatically approved without user confirmation.

                        - `BetaManagedAgentsAlwaysAskPolicy object`

                          Tool calls require user confirmation before execution.

                        - `BetaManagedAgentsAutoPolicy object`

                          The server decides each tool call individually: it judges, from the tool, its input, and the session content so far, whether the call is safe to execute or high-risk, and evaluates it to allow when judged safe and to deny when judged high-risk. A call the server cannot reach a judgement on evaluates to ask, or for some causes to deny, for example when the organization is out of credits or has reached a spend limit.

                    - `BetaManagedAgentsReadToolConfig object`

                      Configuration for the read tool.

                      - `type: "read"`

                      - `enabled: boolean`

                      - `name: "read"`

                      - `permission_policy: BetaManagedAgentsAlwaysAllowPolicy or BetaManagedAgentsAlwaysAskPolicy or BetaManagedAgentsAutoPolicy`

                        Permission policy for tool execution.

                        - `BetaManagedAgentsAlwaysAllowPolicy object`

                          Tool calls are automatically approved without user confirmation.

                        - `BetaManagedAgentsAlwaysAskPolicy object`

                          Tool calls require user confirmation before execution.

                        - `BetaManagedAgentsAutoPolicy object`

                          The server decides each tool call individually: it judges, from the tool, its input, and the session content so far, whether the call is safe to execute or high-risk, and evaluates it to allow when judged safe and to deny when judged high-risk. A call the server cannot reach a judgement on evaluates to ask, or for some causes to deny, for example when the organization is out of credits or has reached a spend limit.

                    - `BetaManagedAgentsWriteToolConfig object`

                      Configuration for the write tool.

                      - `type: "write"`

                      - `enabled: boolean`

                      - `name: "write"`

                      - `permission_policy: BetaManagedAgentsAlwaysAllowPolicy or BetaManagedAgentsAlwaysAskPolicy or BetaManagedAgentsAutoPolicy`

                        Permission policy for tool execution.

                        - `BetaManagedAgentsAlwaysAllowPolicy object`

                          Tool calls are automatically approved without user confirmation.

                        - `BetaManagedAgentsAlwaysAskPolicy object`

                          Tool calls require user confirmation before execution.

                        - `BetaManagedAgentsAutoPolicy object`

                          The server decides each tool call individually: it judges, from the tool, its input, and the session content so far, whether the call is safe to execute or high-risk, and evaluates it to allow when judged safe and to deny when judged high-risk. A call the server cannot reach a judgement on evaluates to ask, or for some causes to deny, for example when the organization is out of credits or has reached a spend limit.

                    - `BetaManagedAgentsGlobToolConfig object`

                      Configuration for the glob tool.

                      - `type: "glob"`

                      - `enabled: boolean`

                      - `name: "glob"`

                      - `permission_policy: BetaManagedAgentsAlwaysAllowPolicy or BetaManagedAgentsAlwaysAskPolicy or BetaManagedAgentsAutoPolicy`

                        Permission policy for tool execution.

                        - `BetaManagedAgentsAlwaysAllowPolicy object`

                          Tool calls are automatically approved without user confirmation.

                        - `BetaManagedAgentsAlwaysAskPolicy object`

                          Tool calls require user confirmation before execution.

                        - `BetaManagedAgentsAutoPolicy object`

                          The server decides each tool call individually: it judges, from the tool, its input, and the session content so far, whether the call is safe to execute or high-risk, and evaluates it to allow when judged safe and to deny when judged high-risk. A call the server cannot reach a judgement on evaluates to ask, or for some causes to deny, for example when the organization is out of credits or has reached a spend limit.

                    - `BetaManagedAgentsGrepToolConfig object`

                      Configuration for the grep tool.

                      - `type: "grep"`

                      - `enabled: boolean`

                      - `name: "grep"`

                      - `permission_policy: BetaManagedAgentsAlwaysAllowPolicy or BetaManagedAgentsAlwaysAskPolicy or BetaManagedAgentsAutoPolicy`

                        Permission policy for tool execution.

                        - `BetaManagedAgentsAlwaysAllowPolicy object`

                          Tool calls are automatically approved without user confirmation.

                        - `BetaManagedAgentsAlwaysAskPolicy object`

                          Tool calls require user confirmation before execution.

                        - `BetaManagedAgentsAutoPolicy object`

                          The server decides each tool call individually: it judges, from the tool, its input, and the session content so far, whether the call is safe to execute or high-risk, and evaluates it to allow when judged safe and to deny when judged high-risk. A call the server cannot reach a judgement on evaluates to ask, or for some causes to deny, for example when the organization is out of credits or has reached a spend limit.

                    - `BetaManagedAgentsWebFetchToolConfig object`

                      Configuration for the web_fetch tool.

                      - `type: "web_fetch"`

                      - `enabled: boolean`

                      - `name: "web_fetch"`

                      - `permission_policy: BetaManagedAgentsAlwaysAllowPolicy or BetaManagedAgentsAlwaysAskPolicy or BetaManagedAgentsAutoPolicy`

                        Permission policy for tool execution.

                        - `BetaManagedAgentsAlwaysAllowPolicy object`

                          Tool calls are automatically approved without user confirmation.

                        - `BetaManagedAgentsAlwaysAskPolicy object`

                          Tool calls require user confirmation before execution.

                        - `BetaManagedAgentsAutoPolicy object`

                          The server decides each tool call individually: it judges, from the tool, its input, and the session content so far, whether the call is safe to execute or high-risk, and evaluates it to allow when judged safe and to deny when judged high-risk. A call the server cannot reach a judgement on evaluates to ask, or for some causes to deny, for example when the organization is out of credits or has reached a spend limit.

                      - `url_sources: BetaManagedAgentsWebFetchURLSources or null`

                        Which sources contribute URLs the tool may fetch, always in the object form. Null when not set, which allows every source.

                        - `client_tool_results: BetaManagedAgentsWebFetchURLSourceToolFilter or null`

                          Which custom tools' results contribute URLs that may be fetched. Null when not set, which allows every custom tool's results.

                          - `BetaManagedAgentsWebFetchURLSourceAll object`

                            Every URL from this source may be fetched. This is the default.

                            - `type: "all"`

                          - `BetaManagedAgentsWebFetchURLSourceNone object`

                            This source contributes no URLs that may be fetched.

                            - `type: "none"`

                          - `BetaManagedAgentsWebFetchURLSourceOnly object`

                            Only the named tools' results contribute URLs that may be fetched.

                            - `type: "only"`

                            - `tools: array of BetaManagedAgentsWebFetchURLSourceToolReference`

                              The tools whose results contribute. Between 1 and 128 entries, each with a different name. An empty list is rejected; use "none" to allow no tool's results.

                              - `type: "tool_reference"`

                                Must be "tool_reference".

                              - `name: string`

                                Name of the tool. Compared exactly, so upper and lower case letters are different.

                                minLength: 1, maxLength: 128

                          - `BetaManagedAgentsWebFetchURLSourceExcept object`

                            Every tool's results contribute URLs that may be fetched, except the named tools' results.

                            - `type: "except"`

                            - `tools: array of BetaManagedAgentsWebFetchURLSourceToolReference`

                              The tools whose results do not contribute. Between 1 and 128 entries, each with a different name. An empty list is rejected; use "all" to leave out no tool's results.

                              - `type: "tool_reference"`

                                Must be "tool_reference".

                              - `name: string`

                                Name of the tool. Compared exactly, so upper and lower case letters are different.

                                minLength: 1, maxLength: 128

                        - `server_tool_results: BetaManagedAgentsWebFetchURLSourceToolFilter or null`

                          Which of the web_search and web_fetch tools' results contribute URLs that may be fetched. Null when not set, which allows both.

                        - `user_input: BetaManagedAgentsWebFetchURLSourceUserInput or null`

                          Whether URLs in the text of user messages may be fetched. Null when not set, which allows them.

                          - `BetaManagedAgentsWebFetchURLSourceAll object`

                            Every URL from this source may be fetched. This is the default.

                          - `BetaManagedAgentsWebFetchURLSourceNone object`

                            This source contributes no URLs that may be fetched.

                      - `allowed_domains: optional array of string`

                      - `blocked_domains: optional array of string`

                      - `max_content_tokens: optional number or null`

                        format: int32

                    - `BetaManagedAgentsWebSearchToolConfig object`

                      Configuration for the web_search tool.

                      - `type: "web_search"`

                      - `enabled: boolean`

                      - `name: "web_search"`

                      - `permission_policy: BetaManagedAgentsAlwaysAllowPolicy or BetaManagedAgentsAlwaysAskPolicy or BetaManagedAgentsAutoPolicy`

                        Permission policy for tool execution.

                        - `BetaManagedAgentsAlwaysAllowPolicy object`

                          Tool calls are automatically approved without user confirmation.

                        - `BetaManagedAgentsAlwaysAskPolicy object`

                          Tool calls require user confirmation before execution.

                        - `BetaManagedAgentsAutoPolicy object`

                          The server decides each tool call individually: it judges, from the tool, its input, and the session content so far, whether the call is safe to execute or high-risk, and evaluates it to allow when judged safe and to deny when judged high-risk. A call the server cannot reach a judgement on evaluates to ask, or for some causes to deny, for example when the organization is out of credits or has reached a spend limit.

                      - `allowed_domains: optional array of string`

                      - `blocked_domains: optional array of string`

                      - `user_location: optional BetaManagedAgentsUserLocation or null`

                        Approximate user location for search result localization.

                        - `type: "approximate"`

                          Location precision. Only "approximate" is supported.

                        - `city: optional string or null`

                          City name.

                          minLength: 1, maxLength: 255

                        - `country: optional string or null`

                          Two-letter ISO 3166-1 country code, uppercase.

                          pattern: ^[A-Z]{2}$

                        - `region: optional string or null`

                          Region or state name.

                          minLength: 1, maxLength: 255

                        - `timezone: optional string or null`

                          IANA timezone identifier, e.g. "America/Los_Angeles".

                          minLength: 1, maxLength: 255

                  - `default_config: BetaManagedAgentsAgentToolsetDefaultConfig`

                    Resolved default configuration for agent tools.

                    - `enabled: boolean`

                    - `permission_policy: BetaManagedAgentsAlwaysAllowPolicy or BetaManagedAgentsAlwaysAskPolicy or BetaManagedAgentsAutoPolicy`

                      Permission policy for tool execution.

                      - `BetaManagedAgentsAlwaysAllowPolicy object`

                        Tool calls are automatically approved without user confirmation.

                      - `BetaManagedAgentsAlwaysAskPolicy object`

                        Tool calls require user confirmation before execution.

                      - `BetaManagedAgentsAutoPolicy object`

                        The server decides each tool call individually: it judges, from the tool, its input, and the session content so far, whether the call is safe to execute or high-risk, and evaluates it to allow when judged safe and to deny when judged high-risk. A call the server cannot reach a judgement on evaluates to ask, or for some causes to deny, for example when the organization is out of credits or has reached a spend limit.

                - `BetaManagedAgentsMCPToolset object`

                  - `type: "mcp_toolset"`

                  - `configs: array of BetaManagedAgentsMCPToolConfig`

                    - `enabled: boolean`

                    - `name: string`

                    - `permission_policy: BetaManagedAgentsAlwaysAllowPolicy or BetaManagedAgentsAlwaysAskPolicy or BetaManagedAgentsAutoPolicy`

                      Permission policy for tool execution.

                      - `BetaManagedAgentsAlwaysAllowPolicy object`

                        Tool calls are automatically approved without user confirmation.

                      - `BetaManagedAgentsAlwaysAskPolicy object`

                        Tool calls require user confirmation before execution.

                      - `BetaManagedAgentsAutoPolicy object`

                        The server decides each tool call individually: it judges, from the tool, its input, and the session content so far, whether the call is safe to execute or high-risk, and evaluates it to allow when judged safe and to deny when judged high-risk. A call the server cannot reach a judgement on evaluates to ask, or for some causes to deny, for example when the organization is out of credits or has reached a spend limit.

                  - `default_config: BetaManagedAgentsMCPToolsetDefaultConfig`

                    Resolved default configuration for all tools from an MCP server.

                    - `enabled: boolean`

                    - `permission_policy: BetaManagedAgentsAlwaysAllowPolicy or BetaManagedAgentsAlwaysAskPolicy or BetaManagedAgentsAutoPolicy`

                      Permission policy for tool execution.

                      - `BetaManagedAgentsAlwaysAllowPolicy object`

                        Tool calls are automatically approved without user confirmation.

                      - `BetaManagedAgentsAlwaysAskPolicy object`

                        Tool calls require user confirmation before execution.

                      - `BetaManagedAgentsAutoPolicy object`

                        The server decides each tool call individually: it judges, from the tool, its input, and the session content so far, whether the call is safe to execute or high-risk, and evaluates it to allow when judged safe and to deny when judged high-risk. A call the server cannot reach a judgement on evaluates to ask, or for some causes to deny, for example when the organization is out of credits or has reached a spend limit.

                  - `mcp_server_name: string`

                - `BetaManagedAgentsCustomTool object`

                  A custom tool as returned in API responses.

                  - `type: "custom"`

                  - `description: string`

                  - `input_schema: BetaManagedAgentsCustomToolInputSchema`

                    JSON Schema for custom tool input parameters.

                    - `type: "object"`

                    - `properties: optional map[unknown] or null`

                    - `required: optional array of string or null`

                  - `name: string`

                  - `permission_policy: optional BetaManagedAgentsAlwaysAllowPolicy or BetaManagedAgentsAlwaysAskPolicy or BetaManagedAgentsAutoPolicy`

                    Permission policy for this tool. Can be absent when none was set, which means always_allow.

                    - `BetaManagedAgentsAlwaysAllowPolicy object`

                      Tool calls are automatically approved without user confirmation.

                    - `BetaManagedAgentsAlwaysAskPolicy object`

                      Tool calls require user confirmation before execution.

                    - `BetaManagedAgentsAutoPolicy object`

                      The server decides each tool call individually: it judges, from the tool, its input, and the session content so far, whether the call is safe to execute or high-risk, and evaluates it to allow when judged safe and to deny when judged high-risk. A call the server cannot reach a judgement on evaluates to ask, or for some causes to deny, for example when the organization is out of credits or has reached a spend limit.

                - `BetaManagedAgentsMemoryToolset20261030 object`

                  The memory toolset of an agent, with every default filled in.

                  - `type: "memory_toolset_20261030"`

                  - `configs: array of BetaManagedAgentsMemoryToolConfig`

                    The entries the request sent, in its order. Empty if it sent none.

                    - `type: BetaManagedAgentsMemoryToolName`

                      The same value as `name`.

                      - `"memory_list"`

                      - `"memory_read"`

                      - `"memory_search"`

                      - `"memory_write"`

                      - `"memory_str_replace"`

                      - `"memory_append"`

                      - `"memory_delete"`

                    - `enabled: boolean`

                    - `name: BetaManagedAgentsMemoryToolName`

                      Memory tool identifier. `memory_list`, `memory_read` and `memory_search` read. `memory_write`, `memory_str_replace`, `memory_append` and `memory_delete` write.

                    - `permission_policy: BetaManagedAgentsAlwaysAllowPolicy or BetaManagedAgentsAlwaysAskPolicy or BetaManagedAgentsAutoPolicy`

                      Permission policy for tool execution.

                      - `BetaManagedAgentsAlwaysAllowPolicy object`

                        Tool calls are automatically approved without user confirmation.

                      - `BetaManagedAgentsAlwaysAskPolicy object`

                        Tool calls require user confirmation before execution.

                      - `BetaManagedAgentsAutoPolicy object`

                        The server decides each tool call individually: it judges, from the tool, its input, and the session content so far, whether the call is safe to execute or high-risk, and evaluates it to allow when judged safe and to deny when judged high-risk. A call the server cannot reach a judgement on evaluates to ask, or for some causes to deny, for example when the organization is out of credits or has reached a spend limit.

                  - `default_config: BetaManagedAgentsAgentToolsetDefaultConfig`

                    Resolved default configuration for agent tools.

              - `version: number`

                Version of the agent the snapshot was taken from.

                format: int32

      - `name: string`

        Human-readable name of the agent.

      - `skills: array of BetaManagedAgentsSandboxSkill`

        Folders of skills available to the agent, with `{session_id}` filled in.

        - `BetaManagedAgentsSandboxPathSkill object`

          A folder in the session's sandbox that contains skills, as returned in API responses.

        - `BetaManagedAgentsS3MountSkill object`

          An S3 folder that contains skills, as returned in API responses.

      - `system: string or null`

        System prompt. Null if unset.

      - `tools: array of BetaManagedAgentsBedrockAgentTool`

        Tool configurations available to the agent.

        - `BetaManagedAgentsAgentToolset20260401 object`

        - `BetaManagedAgentsMCPToolset object`

        - `BetaManagedAgentsCustomTool object`

          A custom tool as returned in API responses.

        - `BetaManagedAgentsMemoryToolset20261030 object`

          The memory toolset of an agent, with every default filled in.

      - `version: number`

        Version of the agent the session was created from.

        format: int32

    - `budget: optional BetaManagedAgentsBudgetLimit or null`

      The session's budget after the update: the new budget when set or replaced, or null when the update removed it. Present only when the update changed the budget.

      - `type: "limit"`

      - `max_list_cost: BetaMonetaryAmount`

        Maximum list cost the session may accrue. List price is used regardless of any negotiated discount, so the cap fires at or before the actual charge.

        - `amount: string`

          Amount in minor units of the currency, as an integer decimal string with no leading zeros: "2500" is $25.00 and "50" is fifty cents. A string rather than a number so no float rounding is ever applied.

          maxLength: 19, pattern: ^(0|[1-9]\d*)$

        - `currency: BetaCurrency`

          Uppercase ISO-4217 currency code. `USD` is the only currency currently supported; the accepted set is closed and grows only when a new currency is priced.

    - `metadata: optional map[string]`

      The session's full metadata after the update, when this field has entries. If the field is absent or `{}`, the metadata did not change or was cleared. To get the metadata, read the session.

    - `title: optional string`

      The session's new title. Present only when the update changed it.

  - `BetaManagedAgentsSessionDeletedEvent object`

    Emitted when a session has been deleted. Terminates any active event stream — no further events will be emitted for this session.

    - `type: "session.deleted"`

    - `id: string`

      Unique identifier for this event.

    - `processed_at: string`

      Timestamp when the session was deleted.

      format: date-time

  - `BetaManagedAgentsSessionUsageEvent object`

    Periodic snapshot of the session's cumulative usage and tracked list cost.

    - `type: "session.usage"`

    - `id: string`

      Unique identifier for this event.

    - `processed_at: string`

      Timestamp when the snapshot was taken.

      format: date-time

    - `usage: BetaManagedAgentsSessionUsageSnapshot`

      The session's cumulative usage at the snapshot time.

      - `active_seconds: optional number`

        Cumulative time in seconds during which the session had at least one thread in running status. Overlapping activity from concurrent threads is counted once. This is the duration the session's runtime cost is priced on.

        format: double

      - `cache_creation: optional BetaManagedAgentsCacheCreationUsage`

        Tokens used to create prompt cache entries, broken down by cache TTL.

        - `ephemeral_1h_input_tokens: optional number`

          Tokens used to create 1-hour ephemeral cache entries.

          format: int64

        - `ephemeral_5m_input_tokens: optional number`

          Tokens used to create 5-minute ephemeral cache entries.

          format: int64

      - `cache_read_input_tokens: optional number`

        Total tokens read from prompt cache.

        format: int64

      - `input_tokens: optional number`

        Total input tokens consumed across all turns.

        format: int64

      - `list_cost: optional BetaMonetaryAmount`

        Cumulative list cost of the session across all turns, priced at public list rates.

      - `output_tokens: optional number`

        Total output tokens generated across all turns.

        format: int64

      - `server_tool_use: optional BetaManagedAgentsServerToolUsage`

        Cumulative server-executed tool usage across all turns.

        - `web_fetch_requests: optional number`

          Number of server-executed web fetch requests.

          format: int32

        - `web_search_requests: optional number`

          Number of server-executed web search requests.

          format: int32

    - `budget: optional BetaManagedAgentsBudgetLimit or null`

      The session's configured budget at the snapshot time, or null when the session has no budget.

  - `BetaManagedAgentsBedrockAgentMCPElicitationEvent object`

    An MCP server needs a person to act before it can finish a tool call, for example to sign in or give consent at a link. MCP calls this an elicitation. The person is the one who signed in through an identity provider and created the session: the `person_actor` in the session's `created_by`. The service sends this event only on a session that a person created and whose agent names a gateway that takes the person's token. On any other session, for example one whose `created_by` is a `role_actor`, a tool call whose MCP server asks ends with an error result.

    Show the request to the person, then send a `user.mcp_elicitation_response` event. Until then, or until a `user.interrupt` reaches the thread, the call waits. Such an interrupt ends the tool call with an error result, and the service applies no answer after it. The wait has no default answer and no time limit, but you can answer only while the session accepts events: a terminated or archived session accepts none. If the person needs a new link, send `accept`. A new link comes only if the MCP server asks again.

    Act on this event when it arrives. Do not wait for `session.status_idle`, which comes only when every thread is idle. The `session.thread_status_idle` event of the waiting thread has `stop_reason.type` `requires_action`, and its `stop_reason.event_ids` holds this event's id.

    - `type: "agent.mcp_elicitation"`

    - `id: string`

      Identifier for this event. A child thread's event has two copies, one in each stream, with the same id. A `user.mcp_elicitation_response` names it in `mcp_elicitation_id`.

      pattern: ^sevt_(local_)?01[1-9A-HJ-NP-Za-km-z]{22}$

    - `mcp_server_name: string`

      Name of the MCP server that asks. It is the same name as on the `agent.mcp_tool_use` event of the waiting call, and it names an entry of `mcp_servers` on the agent whose thread made the call.

    - `mcp_tool_use_id: string`

      The id of the `agent.mcp_tool_use` event of the waiting call. That event has the tool's name. If a child thread made the call, that event may be in the child thread's stream and not in the primary thread's stream. On the primary thread's copy of this event, `session_thread_id` names that thread.

      pattern: ^sevt_(local_)?01[1-9A-HJ-NP-Za-km-z]{22}$

    - `processed_at: string`

      Timestamp when this event was processed.

      format: date-time

    - `request: BetaManagedAgentsBedrockMCPElicitationRequest`

      What the MCP server asks the person to do.

      - `BetaManagedAgentsBedrockMCPElicitationURLRequest object`

        A link that the MCP server asks the person to open. The MCP server writes both the link and the message, and the service checks the form of the link and its host, not the page that it leads to. Every AWS account shares that host, so the host does not show who made the link or where it leads. Treat the link and the message as untrusted content from the MCP server. Show the person the whole link and which MCP server asks (`mcp_server_name` on the `agent.mcp_elicitation` event). Do not fetch or open the link until the person chooses to. Open it in a browser view that neither your application nor a model can read.

        - `type: "url"`

        - `message: string`

          Plain text from the MCP server, at most 10,000 characters. Empty when the MCP server gave none. The service takes the link out of this text: a word that holds the link's host reads `[link removed]`, and the whole text reads `[link removed]` when another word holds a part of the link that can be secret. Show it as plain text. Do not turn any address in it into a clickable link.

        - `url: string or null`

          The link, an `https` address of at most 8,192 bytes on the host `bedrock-agentcore.{region}.amazonaws.com`, where `{region}` is the AWS Region in the gateway's `gateway_arn`, with no port, user name or password. Only the person who created the session can read it. Every other caller gets null: to get the link, your application must read this event while signed in as that person.

    - `session_thread_id: string or null`

      The id of the child thread that made the call. It has a value only on the copy of this event in the primary thread's stream. Null on the child thread's own stream, and when the primary thread made the call. Both copies have the same `id`, so answer once.

      pattern: ^sthr_(local_)?01[1-9A-HJ-NP-Za-km-z]{22}$

  - `BetaManagedAgentsBedrockUserMCPElicitationResponseEvent object`

    An answer to an `agent.mcp_elicitation`, as the service returns it. The event list holds only the answer that the service applied. The response to your send-events request holds this event for every answer, even for an answer that the service did not apply.

    - `type: "user.mcp_elicitation_response"`

    - `id: string`

      Unique identifier for this event.

      pattern: ^sevt_(local_)?01[1-9A-HJ-NP-Za-km-z]{22}$

    - `mcp_elicitation_id: string`

      The id of the `agent.mcp_elicitation` event that this answers.

      pattern: ^sevt_(local_)?01[1-9A-HJ-NP-Za-km-z]{22}$

    - `processed_at: string or null`

      Timestamp when the service applied the answer. Null until then, so it is always null in the response to your send-events request.

      format: date-time

    - `response: BetaManagedAgentsBedrockMCPElicitationResponse`

      The answer. More types can be added: if you read a type that you do not recognize, treat the elicitation as answered.

      - `BetaManagedAgentsBedrockMCPElicitationAccept object`

        Send this in any of three cases: your application has completed the consent (see the parameters of `user.mcp_elicitation_response`), the person has already given the same consent at a different link, or the person needs a new link. The service then makes the tool call again with the same input, and writes no second `agent.mcp_tool_use` event. If the tool is by then removed or disabled, or the `mcp_servers` entry of that name has changed, the service does not make the call, and the tool call ends with an error result. If the first call already changed something, that change can happen twice. `accept` does not show that the consent succeeded: only the MCP server knows that, and it can ask again with a new `agent.mcp_elicitation`.

        - `type: "accept"`

      - `BetaManagedAgentsBedrockMCPElicitationDecline object`

        The person said no. The tool call ends with an error result.

        - `type: "decline"`

      - `BetaManagedAgentsBedrockMCPElicitationCancel object`

        The person left without choosing. The tool call ends with an error result.

        - `type: "cancel"`

    - `sent_by: BetaManagedAgentsCallerIdentity or null`

      The caller that sent this event. Null when no sender was recorded.

    - `session_thread_id: string or null`

      The id of the child thread that waited. Null if the primary thread made the call. It can also be null in the response to your send-events request, for an answer that the service did not apply. This event is in the primary thread's stream.

      pattern: ^sthr_(local_)?01[1-9A-HJ-NP-Za-km-z]{22}$

  - `BetaManagedAgentsSpanModelRequestStartEvent object`

    Emitted when a model request is initiated by the agent.

    - `type: "span.model_request_start"`

    - `id: string`

      Unique identifier for this event.

    - `processed_at: string`

      Timestamp when the model request started.

      format: date-time

  - `BetaManagedAgentsSpanModelRequestEndEvent object`

    Emitted when a model request completes.

    - `type: "span.model_request_end"`

    - `id: string`

      Unique identifier for this event.

    - `is_error: boolean or null`

      Whether the model request resulted in an error.

    - `model_request_start_id: string`

      The id of the corresponding `span.model_request_start` event.

    - `model_usage: BetaManagedAgentsSpanModelUsage`

      Token usage for this model request.

      - `cache_creation_input_tokens: number`

        Tokens used to create prompt cache in this request.

        format: int32

      - `cache_read_input_tokens: number`

        Tokens read from prompt cache in this request.

        format: int32

      - `input_tokens: number`

        Input tokens consumed by this request.

        format: int32

      - `output_tokens: number`

        Output tokens generated by this request.

        format: int32

      - `speed: optional "standard" or "fast" or null`

        Inference speed tier this request actually ran at. Mirrors `usage.speed` on /v1/messages. Only present when the fast-mode beta is active.

        - `"standard"`

        - `"fast"`

    - `processed_at: string`

      Timestamp when the model request completed.

      format: date-time

  - `BetaManagedAgentsSpanOutcomeEvaluationStartEvent object`

    Emitted when an outcome evaluation cycle begins.

    - `type: "span.outcome_evaluation_start"`

    - `id: string`

      Unique identifier for this event.

    - `iteration: number`

      0-indexed revision cycle. 0 is the first evaluation; 1 is the re-evaluation after the first revision; etc.

      format: int32

    - `outcome_id: string`

      The `outc_` ID of the outcome being evaluated.

    - `processed_at: string`

      Timestamp when outcome evaluation started.

      format: date-time

  - `BetaManagedAgentsSpanOutcomeEvaluationOngoingEvent object`

    Periodic heartbeat emitted while an outcome evaluation cycle is in progress. Distinguishes 'evaluation is actively running' from 'evaluation is stuck' between the corresponding `span.outcome_evaluation_start` and `span.outcome_evaluation_end` events.

    - `type: "span.outcome_evaluation_ongoing"`

    - `id: string`

      Unique identifier for this event.

    - `iteration: number`

      0-indexed revision cycle, matching the corresponding `span.outcome_evaluation_start`.

      format: int32

    - `outcome_id: string`

      The `outc_` ID of the outcome being evaluated.

    - `processed_at: string`

      Timestamp when this heartbeat was emitted.

      format: date-time

  - `BetaManagedAgentsSpanOutcomeEvaluationEndEvent object`

    Emitted when an outcome evaluation cycle completes. Carries the verdict and aggregate token usage. A verdict of `needs_revision` means another evaluation cycle follows; `satisfied`, `max_iterations_reached`, `failed`, or `interrupted` are terminal — no further evaluation cycles follow.

    - `type: "span.outcome_evaluation_end"`

    - `id: string`

      Unique identifier for this event.

    - `explanation: string`

      Human-readable explanation of the verdict. For `needs_revision`, describes which criteria failed and why.

    - `iteration: number`

      0-indexed revision cycle, matching the corresponding `span.outcome_evaluation_start`.

      format: int32

    - `outcome_evaluation_start_id: string`

      The id of the corresponding `span.outcome_evaluation_start` event.

    - `outcome_id: string`

      The `outc_` ID of the outcome being evaluated.

    - `processed_at: string`

      Timestamp when outcome evaluation ended.

      format: date-time

    - `result: string`

      Evaluation verdict. 'satisfied': criteria met, session goes idle. 'needs_revision': criteria not met, another revision cycle follows. 'max_iterations_reached': evaluation budget exhausted with criteria still unmet — one final acknowledgment turn follows before the session goes idle, but no further evaluation runs. 'failed': grader determined the rubric does not apply to the deliverables. 'interrupted': user sent an interrupt while evaluation was in progress.

    - `usage: BetaManagedAgentsSpanModelUsage`

      Aggregate token usage for this evaluation cycle. Sums across all grader model requests within the cycle.

  - `BetaManagedAgentsStartEvent object`

    Opens a preview of a buffered event. Carries the previewed event's type and id only. Followed by zero or more event_delta events with the same event id, normally concluded by the buffered event carrying that id. If the producing model request ends without that event (an error or interrupt mid-stream), its terminal span.model_request_end closes the preview. Only sent on stream connections that opt in via event_deltas; never appears in event history.

    - `type: "event_start"`

    - `event: BetaManagedAgentsStartEventPreview`

      The previewed event's type and id. The event type determines which delta types the preview's event_delta events carry: agent.message events stream content_delta fragments; agent.thinking previews are start-only — no deltas follow, and the buffered agent.thinking with the same id concludes them.

      - `BetaManagedAgentsAgentMessagePreview object`

        - `type: "agent.message"`

        - `id: string`

          The id the buffered agent.message will carry if it is emitted. Matches the event_id on this preview's event_delta events.

      - `BetaManagedAgentsAgentThinkingPreview object`

        - `type: "agent.thinking"`

        - `id: string`

          The id the buffered agent.thinking will carry if it is emitted. Start-only — no event_delta events follow.

  - `BetaManagedAgentsDeltaEvent object`

    An incremental update to an event that is still being streamed. Deltas are best-effort and may stop early; when the buffered event with id == event_id is produced it carries the complete content. A model request that ends early (an error or interrupt) produces no buffered event — its terminal span.model_request_end closes the preview. Only sent on stream connections that opt in via event_deltas; never appears in event history.

    - `type: "event_delta"`

    - `delta: BetaManagedAgentsDeltaContent`

      One fragment of the previewed event. The delta type is named for the previewed event's field it streams into: agent.message events stream content_delta fragments, each a partial element of the content array.

      - `type: "content_delta"`

      - `content: BetaManagedAgentsTextBlock`

        A partial element of the content array at index, typed like the element itself — the same shape the buffered agent.message carries in content.

      - `index: optional number`

        Which entry in the previewed event's content array this fragment lands in. Insert content as that entry when the index is new; append to the existing entry otherwise.

    - `event_id: string`

      The id of the event being previewed. Matches event.id on the corresponding event_start and the buffered event that reconciles the preview.

### Example

```bash
curl https://bedrock.$AWS_REGION.amazonaws.com/anthropic/v1/sessions/$SESSION_ID/events/stream \
    -H 'anthropic-version: 2026-10-21' \
    -H 'anthropic-beta: managed-agents-2026-04-01' \
    --aws-sigv4 "aws:amz:$AWS_REGION:bedrock" \
    --user "$AWS_ACCESS_KEY_ID:$AWS_SECRET_ACCESS_KEY" \
    -H "x-amz-security-token: $AWS_SESSION_TOKEN"
```

#### Response (200)

```json
{
  "id": "sevt_011CZkZGPp1iBcp4kaQSihUm",
  "content": [
    {
      "text": "Summarize claim 2291.",
      "type": "text"
    }
  ],
  "sent_by": {
    "arn": "arn:aws:iam::111122223333:role/ExampleRole",
    "role_id": "AROAEXAMPLEID",
    "type": "role_actor"
  },
  "type": "user.message",
  "processed_at": "2026-03-15T10:00:00Z"
}
```

## Domain types

### Beta Managed Agents Bedrock Agent MCP Elicitation Event

- `BetaManagedAgentsBedrockAgentMCPElicitationEvent object`

  An MCP server needs a person to act before it can finish a tool call, for example to sign in or give consent at a link. MCP calls this an elicitation. The person is the one who signed in through an identity provider and created the session: the `person_actor` in the session's `created_by`. The service sends this event only on a session that a person created and whose agent names a gateway that takes the person's token. On any other session, for example one whose `created_by` is a `role_actor`, a tool call whose MCP server asks ends with an error result.

  Show the request to the person, then send a `user.mcp_elicitation_response` event. Until then, or until a `user.interrupt` reaches the thread, the call waits. Such an interrupt ends the tool call with an error result, and the service applies no answer after it. The wait has no default answer and no time limit, but you can answer only while the session accepts events: a terminated or archived session accepts none. If the person needs a new link, send `accept`. A new link comes only if the MCP server asks again.

  Act on this event when it arrives. Do not wait for `session.status_idle`, which comes only when every thread is idle. The `session.thread_status_idle` event of the waiting thread has `stop_reason.type` `requires_action`, and its `stop_reason.event_ids` holds this event's id.

  - `type: "agent.mcp_elicitation"`

  - `id: string`

    Identifier for this event. A child thread's event has two copies, one in each stream, with the same id. A `user.mcp_elicitation_response` names it in `mcp_elicitation_id`.

    pattern: ^sevt_(local_)?01[1-9A-HJ-NP-Za-km-z]{22}$

  - `mcp_server_name: string`

    Name of the MCP server that asks. It is the same name as on the `agent.mcp_tool_use` event of the waiting call, and it names an entry of `mcp_servers` on the agent whose thread made the call.

  - `mcp_tool_use_id: string`

    The id of the `agent.mcp_tool_use` event of the waiting call. That event has the tool's name. If a child thread made the call, that event may be in the child thread's stream and not in the primary thread's stream. On the primary thread's copy of this event, `session_thread_id` names that thread.

    pattern: ^sevt_(local_)?01[1-9A-HJ-NP-Za-km-z]{22}$

  - `processed_at: string`

    Timestamp when this event was processed.

    format: date-time

  - `request: BetaManagedAgentsBedrockMCPElicitationRequest`

    What the MCP server asks the person to do.

    - `BetaManagedAgentsBedrockMCPElicitationURLRequest object`

      A link that the MCP server asks the person to open. The MCP server writes both the link and the message, and the service checks the form of the link and its host, not the page that it leads to. Every AWS account shares that host, so the host does not show who made the link or where it leads. Treat the link and the message as untrusted content from the MCP server. Show the person the whole link and which MCP server asks (`mcp_server_name` on the `agent.mcp_elicitation` event). Do not fetch or open the link until the person chooses to. Open it in a browser view that neither your application nor a model can read.

      - `type: "url"`

      - `message: string`

        Plain text from the MCP server, at most 10,000 characters. Empty when the MCP server gave none. The service takes the link out of this text: a word that holds the link's host reads `[link removed]`, and the whole text reads `[link removed]` when another word holds a part of the link that can be secret. Show it as plain text. Do not turn any address in it into a clickable link.

      - `url: string or null`

        The link, an `https` address of at most 8,192 bytes on the host `bedrock-agentcore.{region}.amazonaws.com`, where `{region}` is the AWS Region in the gateway's `gateway_arn`, with no port, user name or password. Only the person who created the session can read it. Every other caller gets null: to get the link, your application must read this event while signed in as that person.

  - `session_thread_id: string or null`

    The id of the child thread that made the call. It has a value only on the copy of this event in the primary thread's stream. Null on the child thread's own stream, and when the primary thread made the call. Both copies have the same `id`, so answer once.

    pattern: ^sthr_(local_)?01[1-9A-HJ-NP-Za-km-z]{22}$

### Beta Managed Agents Bedrock Agent MCP Tool Result Event

- `BetaManagedAgentsBedrockAgentMCPToolResultEvent object`

  Event representing the result of an MCP tool execution.

  - `type: "agent.mcp_tool_result"`

  - `id: string`

    Unique identifier for this event.

    pattern: ^sevt_(local_)?01[1-9A-HJ-NP-Za-km-z]{22}$

  - `content: array of BetaManagedAgentsTextBlock or BetaManagedAgentsImageBlock or BetaManagedAgentsDocumentBlock or BetaManagedAgentsSearchResultBlock`

    The result content returned by the tool.

    - `BetaManagedAgentsTextBlock object`

      Regular text content.

      - `type: "text"`

      - `text: string`

        The text content.

        minLength: 1

    - `BetaManagedAgentsImageBlock object`

      Image content specified directly as base64 data or as a reference via a URL.

      - `type: "image"`

      - `source: BetaManagedAgentsBase64ImageSource or BetaManagedAgentsURLImageSource or BetaManagedAgentsFileImageSource`

        The source of the image data.

        - `BetaManagedAgentsBase64ImageSource object`

          Base64-encoded image data.

          - `type: "base64"`

          - `data: string`

            Base64-encoded image data.

            minLength: 1

          - `media_type: string`

            MIME type of the image (e.g., "image/png", "image/jpeg", "image/gif", "image/webp").

            minLength: 1

        - `BetaManagedAgentsURLImageSource object`

          Image referenced by URL.

          - `type: "url"`

          - `url: string`

            URL of the image to fetch.

            minLength: 1

        - `BetaManagedAgentsFileImageSource object`

          Image referenced by file ID.

          - `type: "file"`

          - `file_id: string`

            ID of a previously uploaded file.

            minLength: 1

    - `BetaManagedAgentsDocumentBlock object`

      Document content, either specified directly as base64 data, as text, or as a reference via a URL.

      - `type: "document"`

      - `source: BetaManagedAgentsBase64DocumentSource or BetaManagedAgentsPlainTextDocumentSource or BetaManagedAgentsURLDocumentSource or BetaManagedAgentsFileDocumentSource`

        The source of the document data.

        - `BetaManagedAgentsBase64DocumentSource object`

          Base64-encoded document data.

          - `type: "base64"`

          - `data: string`

            Base64-encoded document data.

            minLength: 1

          - `media_type: string`

            MIME type of the document (e.g., "application/pdf").

            minLength: 1

        - `BetaManagedAgentsPlainTextDocumentSource object`

          Plain text document content.

          - `type: "text"`

          - `data: string`

            The plain text content.

            minLength: 1

          - `media_type: "text/plain"`

            MIME type of the text content. Must be "text/plain".

        - `BetaManagedAgentsURLDocumentSource object`

          Document referenced by URL.

          - `type: "url"`

          - `url: string`

            URL of the document to fetch.

            minLength: 1

        - `BetaManagedAgentsFileDocumentSource object`

          Document referenced by file ID.

          - `type: "file"`

          - `file_id: string`

            ID of a previously uploaded file.

            minLength: 1

      - `context: optional string or null`

        Additional context about the document for the model.

      - `title: optional string or null`

        The title of the document.

    - `BetaManagedAgentsSearchResultBlock object`

      A block containing a web search result.

      - `type: "search_result"`

      - `citations: BetaManagedAgentsSearchResultCitations`

        Citation settings for this search result.

        - `enabled: boolean`

          Whether citations are enabled for this search result.

      - `content: array of BetaManagedAgentsSearchResultContent`

        Array of text content blocks from the search result.

        - `type: "text"`

        - `text: string`

          The text content.

          minLength: 1

      - `source: string`

        The URL source of the search result.

        minLength: 1

      - `title: string`

        The title of the search result.

        minLength: 1

  - `is_error: boolean`

    Whether the tool execution resulted in an error.

  - `mcp_tool_use_id: string`

    The id of the `agent.mcp_tool_use` event this result corresponds to.

    pattern: ^sevt_(local_)?01[1-9A-HJ-NP-Za-km-z]{22}$

  - `processed_at: string or null`

    Timestamp when this event was processed. Null while the result is queued.

    format: date-time

### Beta Managed Agents Bedrock Agent Tool Result Event

- `BetaManagedAgentsBedrockAgentToolResultEvent object`

  The result of a tool call that the service ran or ended itself, such as a memory tool call, or a built-in tool call that was interrupted or denied. A call that goes to the sandbox normally gets a `user.tool_result` event instead, even when the sandbox does not start or stops answering. Clients cannot send either event.

  - `type: "agent.tool_result"`

  - `id: string`

    Unique identifier for this event.

    pattern: ^sevt_(local_)?01[1-9A-HJ-NP-Za-km-z]{22}$

  - `content: array of BetaManagedAgentsTextBlock or BetaManagedAgentsImageBlock or BetaManagedAgentsDocumentBlock or BetaManagedAgentsSearchResultBlock`

    The result content returned by the tool.

    - `BetaManagedAgentsTextBlock object`

      Regular text content.

      - `type: "text"`

      - `text: string`

        The text content.

        minLength: 1

    - `BetaManagedAgentsImageBlock object`

      Image content specified directly as base64 data or as a reference via a URL.

      - `type: "image"`

      - `source: BetaManagedAgentsBase64ImageSource or BetaManagedAgentsURLImageSource or BetaManagedAgentsFileImageSource`

        The source of the image data.

        - `BetaManagedAgentsBase64ImageSource object`

          Base64-encoded image data.

          - `type: "base64"`

          - `data: string`

            Base64-encoded image data.

            minLength: 1

          - `media_type: string`

            MIME type of the image (e.g., "image/png", "image/jpeg", "image/gif", "image/webp").

            minLength: 1

        - `BetaManagedAgentsURLImageSource object`

          Image referenced by URL.

          - `type: "url"`

          - `url: string`

            URL of the image to fetch.

            minLength: 1

        - `BetaManagedAgentsFileImageSource object`

          Image referenced by file ID.

          - `type: "file"`

          - `file_id: string`

            ID of a previously uploaded file.

            minLength: 1

    - `BetaManagedAgentsDocumentBlock object`

      Document content, either specified directly as base64 data, as text, or as a reference via a URL.

      - `type: "document"`

      - `source: BetaManagedAgentsBase64DocumentSource or BetaManagedAgentsPlainTextDocumentSource or BetaManagedAgentsURLDocumentSource or BetaManagedAgentsFileDocumentSource`

        The source of the document data.

        - `BetaManagedAgentsBase64DocumentSource object`

          Base64-encoded document data.

          - `type: "base64"`

          - `data: string`

            Base64-encoded document data.

            minLength: 1

          - `media_type: string`

            MIME type of the document (e.g., "application/pdf").

            minLength: 1

        - `BetaManagedAgentsPlainTextDocumentSource object`

          Plain text document content.

          - `type: "text"`

          - `data: string`

            The plain text content.

            minLength: 1

          - `media_type: "text/plain"`

            MIME type of the text content. Must be "text/plain".

        - `BetaManagedAgentsURLDocumentSource object`

          Document referenced by URL.

          - `type: "url"`

          - `url: string`

            URL of the document to fetch.

            minLength: 1

        - `BetaManagedAgentsFileDocumentSource object`

          Document referenced by file ID.

          - `type: "file"`

          - `file_id: string`

            ID of a previously uploaded file.

            minLength: 1

      - `context: optional string or null`

        Additional context about the document for the model.

      - `title: optional string or null`

        The title of the document.

    - `BetaManagedAgentsSearchResultBlock object`

      A block containing a web search result.

      - `type: "search_result"`

      - `citations: BetaManagedAgentsSearchResultCitations`

        Citation settings for this search result.

        - `enabled: boolean`

          Whether citations are enabled for this search result.

      - `content: array of BetaManagedAgentsSearchResultContent`

        Array of text content blocks from the search result.

        - `type: "text"`

        - `text: string`

          The text content.

          minLength: 1

      - `source: string`

        The URL source of the search result.

        minLength: 1

      - `title: string`

        The title of the search result.

        minLength: 1

  - `is_error: boolean`

    Whether the tool execution resulted in an error.

  - `processed_at: string or null`

    Timestamp when this event was processed. Null while the result is queued.

    format: date-time

  - `tool_use_id: string`

    The id of the `agent.tool_use` event this result corresponds to.

    pattern: ^sevt_(local_)?01[1-9A-HJ-NP-Za-km-z]{22}$

### Beta Managed Agents Bedrock Document Block

- `BetaManagedAgentsBedrockDocumentBlock object`

  Document content, specified directly as base64 data or as text. Amazon Bedrock does not take a document by URL or by file ID. A base64 document must be a PDF, with `media_type` set to `application/pdf`.

  - `type: "document"`

  - `source: BetaManagedAgentsBedrockDocumentSource`

    The source of the document data.

    - `BetaManagedAgentsBase64DocumentSource object`

      Base64-encoded document data.

      - `type: "base64"`

      - `data: string`

        Base64-encoded document data.

        minLength: 1

      - `media_type: string`

        MIME type of the document (e.g., "application/pdf").

        minLength: 1

    - `BetaManagedAgentsPlainTextDocumentSource object`

      Plain text document content.

      - `type: "text"`

      - `data: string`

        The plain text content.

        minLength: 1

      - `media_type: "text/plain"`

        MIME type of the text content. Must be "text/plain".

  - `context: optional string or null`

    Additional context about the document for the model.

  - `title: optional string or null`

    The title of the document.

### Beta Managed Agents Bedrock Document Source

- `BetaManagedAgentsBedrockDocumentSource = BetaManagedAgentsBase64DocumentSource or BetaManagedAgentsPlainTextDocumentSource`

  Union type for document source variants on Amazon Bedrock.

  - `BetaManagedAgentsBase64DocumentSource object`

    Base64-encoded document data.

    - `type: "base64"`

    - `data: string`

      Base64-encoded document data.

      minLength: 1

    - `media_type: string`

      MIME type of the document (e.g., "application/pdf").

      minLength: 1

  - `BetaManagedAgentsPlainTextDocumentSource object`

    Plain text document content.

    - `type: "text"`

    - `data: string`

      The plain text content.

      minLength: 1

    - `media_type: "text/plain"`

      MIME type of the text content. Must be "text/plain".

### Beta Managed Agents Bedrock Event Params

- `BetaManagedAgentsBedrockEventParams = BetaManagedAgentsBedrockUserMessageEventParams or BetaManagedAgentsUserInterruptEventParams or BetaManagedAgentsUserToolConfirmationEventParams or 3 more`

  Union type for event parameters that can be sent to a session on Amazon Bedrock.

  - `BetaManagedAgentsBedrockUserMessageEventParams object`

    Parameters for sending a user message to the session.

    - `type: "user.message"`

    - `content: array of BetaManagedAgentsBedrockUserContentBlock`

      Array of content blocks for the user message.

      - `BetaManagedAgentsTextBlock object`

        Regular text content.

        - `type: "text"`

        - `text: string`

          The text content.

          minLength: 1

      - `BetaManagedAgentsBedrockImageBlock object`

        Image content, specified directly as base64 data. Amazon Bedrock does not take an image by URL or by file ID.

        - `type: "image"`

        - `source: BetaManagedAgentsBedrockImageSource`

          The source of the image data.

          - `BetaManagedAgentsBase64ImageSource object`

            Base64-encoded image data.

            - `type: "base64"`

            - `data: string`

              Base64-encoded image data.

              minLength: 1

            - `media_type: string`

              MIME type of the image (e.g., "image/png", "image/jpeg", "image/gif", "image/webp").

              minLength: 1

      - `BetaManagedAgentsBedrockDocumentBlock object`

        Document content, specified directly as base64 data or as text. Amazon Bedrock does not take a document by URL or by file ID. A base64 document must be a PDF, with `media_type` set to `application/pdf`.

        - `type: "document"`

        - `source: BetaManagedAgentsBedrockDocumentSource`

          The source of the document data.

          - `BetaManagedAgentsBase64DocumentSource object`

            Base64-encoded document data.

            - `type: "base64"`

            - `data: string`

              Base64-encoded document data.

              minLength: 1

            - `media_type: string`

              MIME type of the document (e.g., "application/pdf").

              minLength: 1

          - `BetaManagedAgentsPlainTextDocumentSource object`

            Plain text document content.

            - `type: "text"`

            - `data: string`

              The plain text content.

              minLength: 1

            - `media_type: "text/plain"`

              MIME type of the text content. Must be "text/plain".

        - `context: optional string or null`

          Additional context about the document for the model.

        - `title: optional string or null`

          The title of the document.

  - `BetaManagedAgentsUserInterruptEventParams object`

    Parameters for sending an interrupt to pause the agent.

    - `type: "user.interrupt"`

    - `session_thread_id: optional string or null`

      If absent, interrupts every non-archived thread in a multiagent session (or the primary alone in a single-agent session). If present, interrupts only the named thread.

  - `BetaManagedAgentsUserToolConfirmationEventParams object`

    Parameters for confirming or denying a tool execution request.

    - `type: "user.tool_confirmation"`

    - `result: "allow" or "deny"`

      The confirmation result: 'allow' or 'deny'.

      - `"allow"`

      - `"deny"`

    - `tool_use_id: string`

      The id of the `agent.tool_use`, `agent.mcp_tool_use` or `agent.custom_tool_use` event this confirmation answers. That event has `evaluated_permission` `ask`. Answer as soon as it arrives. A `session.status_idle` [event's](https://platform.claude.com/docs/en/api/beta/sessions/events/list?sdk=http#beta_managed_agents_session_requires_action.event_ids) `stop_reason.event_ids` field can also list the id, but that event can come much later, or never.

      minLength: 1, maxLength: 128

    - `deny_message: optional string or null`

      Optional message providing context for a 'deny' decision. Only allowed when result is 'deny'.

      maxLength: 10000

  - `BetaManagedAgentsUserCustomToolResultEventParams object`

    Parameters for providing the result of a custom tool execution.

    - `type: "user.custom_tool_result"`

    - `custom_tool_use_id: string`

      The id of the `agent.custom_tool_use` event this result corresponds to. A `session.status_idle` [event's](https://platform.claude.com/docs/en/api/beta/sessions/events/list?sdk=http#beta_managed_agents_session_requires_action.event_ids) `stop_reason.event_ids` field can also list the id, but that event can come much later, or never.

      minLength: 1, maxLength: 128

    - `content: optional array of BetaManagedAgentsTextBlock or BetaManagedAgentsImageBlock or BetaManagedAgentsDocumentBlock or BetaManagedAgentsSearchResultBlock`

      The result content returned by the tool.

      - `BetaManagedAgentsTextBlock object`

        Regular text content.

      - `BetaManagedAgentsImageBlock object`

        Image content specified directly as base64 data or as a reference via a URL.

        - `type: "image"`

        - `source: BetaManagedAgentsBase64ImageSource or BetaManagedAgentsURLImageSource or BetaManagedAgentsFileImageSource`

          The source of the image data.

          - `BetaManagedAgentsBase64ImageSource object`

            Base64-encoded image data.

          - `BetaManagedAgentsURLImageSource object`

            Image referenced by URL.

            - `type: "url"`

            - `url: string`

              URL of the image to fetch.

              minLength: 1

          - `BetaManagedAgentsFileImageSource object`

            Image referenced by file ID.

            - `type: "file"`

            - `file_id: string`

              ID of a previously uploaded file.

              minLength: 1

      - `BetaManagedAgentsDocumentBlock object`

        Document content, either specified directly as base64 data, as text, or as a reference via a URL.

        - `type: "document"`

        - `source: BetaManagedAgentsBase64DocumentSource or BetaManagedAgentsPlainTextDocumentSource or BetaManagedAgentsURLDocumentSource or BetaManagedAgentsFileDocumentSource`

          The source of the document data.

          - `BetaManagedAgentsBase64DocumentSource object`

            Base64-encoded document data.

          - `BetaManagedAgentsPlainTextDocumentSource object`

            Plain text document content.

          - `BetaManagedAgentsURLDocumentSource object`

            Document referenced by URL.

            - `type: "url"`

            - `url: string`

              URL of the document to fetch.

              minLength: 1

          - `BetaManagedAgentsFileDocumentSource object`

            Document referenced by file ID.

            - `type: "file"`

            - `file_id: string`

              ID of a previously uploaded file.

              minLength: 1

        - `context: optional string or null`

          Additional context about the document for the model.

        - `title: optional string or null`

          The title of the document.

      - `BetaManagedAgentsSearchResultBlock object`

        A block containing a web search result.

        - `type: "search_result"`

        - `citations: BetaManagedAgentsSearchResultCitations`

          Citation settings for this search result.

          - `enabled: boolean`

            Whether citations are enabled for this search result.

        - `content: array of BetaManagedAgentsSearchResultContent`

          Array of text content blocks from the search result.

          - `type: "text"`

          - `text: string`

            The text content.

            minLength: 1

        - `source: string`

          The URL source of the search result.

          minLength: 1

        - `title: string`

          The title of the search result.

          minLength: 1

    - `is_error: optional boolean or null`

      Whether the tool execution resulted in an error.

  - `BetaManagedAgentsSystemMessageEventParams object`

    Privileged context for the accompanying turn and all subsequent turns, appended to the session's system context as a `role: "system"` turn rather than replacing the top-level system prompt. At most one per request: it must be the final event and immediately follow the `user.message`, `user.tool_result`, or `user.custom_tool_result` it accompanies. Only supported on models that accept mid-conversation system messages.

    - `type: "system.message"`

    - `content: array of BetaManagedAgentsSystemContentBlock`

      System content blocks to append. Text-only.

      - `type: "text"`

      - `text: string`

        The text content.

        minLength: 1

  - `BetaManagedAgentsBedrockUserMCPElicitationResponseEventParams object`

    Parameters for answering an `agent.mcp_elicitation` event. Your application must send it while signed in as the person who created the session. Signing in at the link does not complete a consent: after it, the browser returns to your application, and your application reports that return on a route that AWS defines, with the credentials of whoever is signed in to your application in that browser.

    Send `accept` after that step, or in the other cases that `accept` lists. Amazon Bedrock can also send `accept` after that step, as the person. A second answer has no effect, so your application can always send its own. Send `decline` if the person says no, and `cancel` if the person leaves without choosing. An answer, an interrupt, an archive or a delete does not disable the link or take back a consent.

    The service applies only the first answer. A 200 response does not show that the service applied your answer. On a session that accepts events, a repeated answer gets a 200 response, and so does an answer after the call has ended. To find the applied answer, look in the session's event list, not a child thread's, for an event with this `mcp_elicitation_id`. If there is none, the elicitation still waits only if its id is in `stop_reason.event_ids` of the latest status event of a thread that is not `terminated`.

    A send-events request that holds this event can also hold other `user.mcp_elicitation_response` events and `user.interrupt` events, and fails with a 400 error if it holds any other type. Events apply in the order sent, so an `accept` followed by a `user.interrupt` that reaches the thread makes no tool call. If the service does not support MCP elicitation, a request that holds this event fails with a 400 error.

    - `type: "user.mcp_elicitation_response"`

    - `mcp_elicitation_id: string`

      The id of the `agent.mcp_elicitation` event to answer. 1-128 characters, starting with `sevt_`. An id that matches no such event in the session fails with a 400 error. When the error has details, `error.details.error_code` is `mcp_elicitation_not_found`.

      minLength: 1, maxLength: 128, pattern: ^sevt_

    - `response: BetaManagedAgentsBedrockMCPElicitationResponse`

      The answer, as an object with `type` set to `accept`, `decline` or `cancel`, for example `{"type": "accept"}`.

      - `BetaManagedAgentsBedrockMCPElicitationAccept object`

        Send this in any of three cases: your application has completed the consent (see the parameters of `user.mcp_elicitation_response`), the person has already given the same consent at a different link, or the person needs a new link. The service then makes the tool call again with the same input, and writes no second `agent.mcp_tool_use` event. If the tool is by then removed or disabled, or the `mcp_servers` entry of that name has changed, the service does not make the call, and the tool call ends with an error result. If the first call already changed something, that change can happen twice. `accept` does not show that the consent succeeded: only the MCP server knows that, and it can ask again with a new `agent.mcp_elicitation`.

        - `type: "accept"`

      - `BetaManagedAgentsBedrockMCPElicitationDecline object`

        The person said no. The tool call ends with an error result.

        - `type: "decline"`

      - `BetaManagedAgentsBedrockMCPElicitationCancel object`

        The person left without choosing. The tool call ends with an error result.

        - `type: "cancel"`

### Beta Managed Agents Bedrock Image Block

- `BetaManagedAgentsBedrockImageBlock object`

  Image content, specified directly as base64 data. Amazon Bedrock does not take an image by URL or by file ID.

  - `type: "image"`

  - `source: BetaManagedAgentsBedrockImageSource`

    The source of the image data.

    - `BetaManagedAgentsBase64ImageSource object`

      Base64-encoded image data.

      - `type: "base64"`

      - `data: string`

        Base64-encoded image data.

        minLength: 1

      - `media_type: string`

        MIME type of the image (e.g., "image/png", "image/jpeg", "image/gif", "image/webp").

        minLength: 1

### Beta Managed Agents Bedrock Image Source

- `BetaManagedAgentsBedrockImageSource = BetaManagedAgentsBase64ImageSource`

  Union type for image source variants on Amazon Bedrock.

  - `BetaManagedAgentsBase64ImageSource object`

    Base64-encoded image data.

    - `type: "base64"`

    - `data: string`

      Base64-encoded image data.

      minLength: 1

    - `media_type: string`

      MIME type of the image (e.g., "image/png", "image/jpeg", "image/gif", "image/webp").

      minLength: 1

### Beta Managed Agents Bedrock Input Event

- `BetaManagedAgentsBedrockInputEvent = BetaManagedAgentsBedrockUserMessageEvent or BetaManagedAgentsBedrockUserInterruptEvent or BetaManagedAgentsBedrockUserToolConfirmationEvent or 3 more`

  Union type for events that can be sent to a session on Amazon Bedrock, as the server returns them.

  - `BetaManagedAgentsBedrockUserMessageEvent object`

    A user message event in the session conversation.

    - `type: "user.message"`

    - `id: string`

      Unique identifier for this event.

      pattern: ^sevt_(local_)?01[1-9A-HJ-NP-Za-km-z]{22}$

    - `content: array of BetaManagedAgentsTextBlock or BetaManagedAgentsImageBlock or BetaManagedAgentsDocumentBlock or BetaManagedAgentsRedactedBlock`

      Array of content blocks comprising the user message.

      - `BetaManagedAgentsTextBlock object`

        Regular text content.

        - `type: "text"`

        - `text: string`

          The text content.

          minLength: 1

      - `BetaManagedAgentsImageBlock object`

        Image content specified directly as base64 data or as a reference via a URL.

        - `type: "image"`

        - `source: BetaManagedAgentsBase64ImageSource or BetaManagedAgentsURLImageSource or BetaManagedAgentsFileImageSource`

          The source of the image data.

          - `BetaManagedAgentsBase64ImageSource object`

            Base64-encoded image data.

            - `type: "base64"`

            - `data: string`

              Base64-encoded image data.

              minLength: 1

            - `media_type: string`

              MIME type of the image (e.g., "image/png", "image/jpeg", "image/gif", "image/webp").

              minLength: 1

          - `BetaManagedAgentsURLImageSource object`

            Image referenced by URL.

            - `type: "url"`

            - `url: string`

              URL of the image to fetch.

              minLength: 1

          - `BetaManagedAgentsFileImageSource object`

            Image referenced by file ID.

            - `type: "file"`

            - `file_id: string`

              ID of a previously uploaded file.

              minLength: 1

      - `BetaManagedAgentsDocumentBlock object`

        Document content, either specified directly as base64 data, as text, or as a reference via a URL.

        - `type: "document"`

        - `source: BetaManagedAgentsBase64DocumentSource or BetaManagedAgentsPlainTextDocumentSource or BetaManagedAgentsURLDocumentSource or BetaManagedAgentsFileDocumentSource`

          The source of the document data.

          - `BetaManagedAgentsBase64DocumentSource object`

            Base64-encoded document data.

            - `type: "base64"`

            - `data: string`

              Base64-encoded document data.

              minLength: 1

            - `media_type: string`

              MIME type of the document (e.g., "application/pdf").

              minLength: 1

          - `BetaManagedAgentsPlainTextDocumentSource object`

            Plain text document content.

            - `type: "text"`

            - `data: string`

              The plain text content.

              minLength: 1

            - `media_type: "text/plain"`

              MIME type of the text content. Must be "text/plain".

          - `BetaManagedAgentsURLDocumentSource object`

            Document referenced by URL.

            - `type: "url"`

            - `url: string`

              URL of the document to fetch.

              minLength: 1

          - `BetaManagedAgentsFileDocumentSource object`

            Document referenced by file ID.

            - `type: "file"`

            - `file_id: string`

              ID of a previously uploaded file.

              minLength: 1

        - `context: optional string or null`

          Additional context about the document for the model.

        - `title: optional string or null`

          The title of the document.

      - `BetaManagedAgentsRedactedBlock object`

        Placeholder for content withheld by Anthropic model policy.

        - `type: "redacted"`

    - `sent_by: BetaManagedAgentsCallerIdentity or null`

      The caller that sent this event. Null when no sender was recorded.

      - `BetaManagedAgentsPersonActor object`

        A person who signed in through an identity provider.

        - `type: "person_actor"`

        - `issuer: string`

          The person's identity provider.

          maxLength: 512

        - `subject: string`

          The person's subject at that identity provider.

          maxLength: 1024

      - `BetaManagedAgentsRoleActor object`

        An IAM role.

        - `type: "role_actor"`

        - `arn: string`

          The IAM role's ARN.

          maxLength: 768

        - `role_id: string`

          The IAM role's unique ID.

          maxLength: 128

      - `BetaManagedAgentsIAMUserActor object`

        An IAM user.

        - `type: "iam_user_actor"`

        - `arn: string`

          The IAM user's ARN at the time of the request. Renaming the user changes its ARN and not its ID.

          maxLength: 768

        - `iam_user_id: string`

          The IAM user's unique ID.

          maxLength: 128

      - `BetaManagedAgentsRootUserActor object`

        The root user of an AWS account.

        - `type: "root_user_actor"`

        - `arn: string`

          The root user's ARN.

          maxLength: 768

    - `processed_at: optional string`

      Timestamp when the agent finished processing this message. Omitted while the event is queued.

      format: date-time

  - `BetaManagedAgentsBedrockUserInterruptEvent object`

    An interrupt event that pauses agent execution and returns control to the user.

    - `type: "user.interrupt"`

    - `id: string`

      Unique identifier for this event.

      pattern: ^sevt_(local_)?01[1-9A-HJ-NP-Za-km-z]{22}$

    - `sent_by: BetaManagedAgentsCallerIdentity or null`

      The caller that sent this event. Null when no sender was recorded.

    - `processed_at: optional string`

      Timestamp when the interrupt was processed. Omitted while the event is queued.

      format: date-time

    - `session_thread_id: optional string`

      If absent, interrupts every non-archived thread in a multiagent session (or the primary alone in a single-agent session). If present, interrupts only the named thread.

      pattern: ^sthr_(local_)?01[1-9A-HJ-NP-Za-km-z]{22}$

  - `BetaManagedAgentsBedrockUserToolConfirmationEvent object`

    A tool confirmation event that approves or denies a pending tool execution.

    - `type: "user.tool_confirmation"`

    - `id: string`

      Unique identifier for this event.

      pattern: ^sevt_(local_)?01[1-9A-HJ-NP-Za-km-z]{22}$

    - `result: "allow" or "deny"`

      The confirmation result: 'allow' or 'deny'.

      - `"allow"`

      - `"deny"`

    - `sent_by: BetaManagedAgentsCallerIdentity or null`

      The caller that sent this event. Null when no sender was recorded.

    - `tool_use_id: string`

      The id of the `agent.tool_use`, `agent.mcp_tool_use` or `agent.custom_tool_use` event this confirmation answers. That event has `evaluated_permission` `ask`. A `session.status_idle` event's `stop_reason.event_ids` field can also list the id, but that event can come much later, or never.

      pattern: ^(sevt_|toolu_)[A-Za-z0-9_-]+$

    - `deny_message: optional string`

      Message providing context for a 'deny' decision.

    - `processed_at: optional string`

      Timestamp when the confirmation was processed. Omitted while the event is queued.

      format: date-time

    - `session_thread_id: optional string`

      Set by the server to the subagent thread this confirmation was routed to. Omitted when it was routed to the primary thread.

      pattern: ^sthr_(local_)?01[1-9A-HJ-NP-Za-km-z]{22}$

  - `BetaManagedAgentsBedrockUserCustomToolResultEvent object`

    Event sent by the client providing the result of a custom tool execution.

    - `type: "user.custom_tool_result"`

    - `id: string`

      Unique identifier for this event.

      pattern: ^sevt_(local_)?01[1-9A-HJ-NP-Za-km-z]{22}$

    - `custom_tool_use_id: string`

      The id of the `agent.custom_tool_use` event this result corresponds to. A `session.status_idle` event's `stop_reason.event_ids` field can also list the id, but that event can come much later, or never.

    - `sent_by: BetaManagedAgentsCallerIdentity or null`

      The caller that sent this event. Null when no sender was recorded.

    - `content: optional array of BetaManagedAgentsTextBlock or BetaManagedAgentsImageBlock or BetaManagedAgentsDocumentBlock or BetaManagedAgentsSearchResultBlock`

      The result content returned by the tool.

      - `BetaManagedAgentsTextBlock object`

        Regular text content.

      - `BetaManagedAgentsImageBlock object`

        Image content specified directly as base64 data or as a reference via a URL.

      - `BetaManagedAgentsDocumentBlock object`

        Document content, either specified directly as base64 data, as text, or as a reference via a URL.

      - `BetaManagedAgentsSearchResultBlock object`

        A block containing a web search result.

        - `type: "search_result"`

        - `citations: BetaManagedAgentsSearchResultCitations`

          Citation settings for this search result.

          - `enabled: boolean`

            Whether citations are enabled for this search result.

        - `content: array of BetaManagedAgentsSearchResultContent`

          Array of text content blocks from the search result.

          - `type: "text"`

          - `text: string`

            The text content.

            minLength: 1

        - `source: string`

          The URL source of the search result.

          minLength: 1

        - `title: string`

          The title of the search result.

          minLength: 1

    - `is_error: optional boolean`

      Whether the tool execution resulted in an error.

    - `processed_at: optional string`

      Timestamp when this result was processed. Omitted while the event is queued.

      format: date-time

    - `session_thread_id: optional string`

      Set by the server to the subagent thread this result was routed to. Omitted when it was routed to the primary thread.

      pattern: ^sthr_(local_)?01[1-9A-HJ-NP-Za-km-z]{22}$

  - `BetaManagedAgentsBedrockSystemMessageEvent object`

    A mid-conversation system message event. Carries system-role content that is appended to the session as a `role: "system"` turn.

    - `type: "system.message"`

    - `id: string`

      Unique identifier for this event.

      pattern: ^sevt_(local_)?01[1-9A-HJ-NP-Za-km-z]{22}$

    - `content: array of BetaManagedAgentsSystemContentBlock`

      System content blocks. Text-only.

      - `type: "text"`

      - `text: string`

        The text content.

        minLength: 1

    - `sent_by: BetaManagedAgentsCallerIdentity or null`

      The caller that sent this event. Null when no sender was recorded.

    - `processed_at: optional string`

      Timestamp when this system message was processed. Omitted while the event is queued.

      format: date-time

  - `BetaManagedAgentsBedrockUserMCPElicitationResponseEvent object`

    An answer to an `agent.mcp_elicitation`, as the service returns it. The event list holds only the answer that the service applied. The response to your send-events request holds this event for every answer, even for an answer that the service did not apply.

    - `type: "user.mcp_elicitation_response"`

    - `id: string`

      Unique identifier for this event.

      pattern: ^sevt_(local_)?01[1-9A-HJ-NP-Za-km-z]{22}$

    - `mcp_elicitation_id: string`

      The id of the `agent.mcp_elicitation` event that this answers.

      pattern: ^sevt_(local_)?01[1-9A-HJ-NP-Za-km-z]{22}$

    - `processed_at: string or null`

      Timestamp when the service applied the answer. Null until then, so it is always null in the response to your send-events request.

      format: date-time

    - `response: BetaManagedAgentsBedrockMCPElicitationResponse`

      The answer. More types can be added: if you read a type that you do not recognize, treat the elicitation as answered.

      - `BetaManagedAgentsBedrockMCPElicitationAccept object`

        Send this in any of three cases: your application has completed the consent (see the parameters of `user.mcp_elicitation_response`), the person has already given the same consent at a different link, or the person needs a new link. The service then makes the tool call again with the same input, and writes no second `agent.mcp_tool_use` event. If the tool is by then removed or disabled, or the `mcp_servers` entry of that name has changed, the service does not make the call, and the tool call ends with an error result. If the first call already changed something, that change can happen twice. `accept` does not show that the consent succeeded: only the MCP server knows that, and it can ask again with a new `agent.mcp_elicitation`.

        - `type: "accept"`

      - `BetaManagedAgentsBedrockMCPElicitationDecline object`

        The person said no. The tool call ends with an error result.

        - `type: "decline"`

      - `BetaManagedAgentsBedrockMCPElicitationCancel object`

        The person left without choosing. The tool call ends with an error result.

        - `type: "cancel"`

    - `sent_by: BetaManagedAgentsCallerIdentity or null`

      The caller that sent this event. Null when no sender was recorded.

    - `session_thread_id: string or null`

      The id of the child thread that waited. Null if the primary thread made the call. It can also be null in the response to your send-events request, for an answer that the service did not apply. This event is in the primary thread's stream.

      pattern: ^sthr_(local_)?01[1-9A-HJ-NP-Za-km-z]{22}$

### Beta Managed Agents Bedrock MCP Elicitation Accept

- `BetaManagedAgentsBedrockMCPElicitationAccept object`

  Send this in any of three cases: your application has completed the consent (see the parameters of `user.mcp_elicitation_response`), the person has already given the same consent at a different link, or the person needs a new link. The service then makes the tool call again with the same input, and writes no second `agent.mcp_tool_use` event. If the tool is by then removed or disabled, or the `mcp_servers` entry of that name has changed, the service does not make the call, and the tool call ends with an error result. If the first call already changed something, that change can happen twice. `accept` does not show that the consent succeeded: only the MCP server knows that, and it can ask again with a new `agent.mcp_elicitation`.

  - `type: "accept"`

### Beta Managed Agents Bedrock MCP Elicitation Cancel

- `BetaManagedAgentsBedrockMCPElicitationCancel object`

  The person left without choosing. The tool call ends with an error result.

  - `type: "cancel"`

### Beta Managed Agents Bedrock MCP Elicitation Decline

- `BetaManagedAgentsBedrockMCPElicitationDecline object`

  The person said no. The tool call ends with an error result.

  - `type: "decline"`

### Beta Managed Agents Bedrock MCP Elicitation Request

- `BetaManagedAgentsBedrockMCPElicitationRequest = BetaManagedAgentsBedrockMCPElicitationURLRequest`

  A request from an MCP server to the person who created the session.

  - `BetaManagedAgentsBedrockMCPElicitationURLRequest object`

    A link that the MCP server asks the person to open. The MCP server writes both the link and the message, and the service checks the form of the link and its host, not the page that it leads to. Every AWS account shares that host, so the host does not show who made the link or where it leads. Treat the link and the message as untrusted content from the MCP server. Show the person the whole link and which MCP server asks (`mcp_server_name` on the `agent.mcp_elicitation` event). Do not fetch or open the link until the person chooses to. Open it in a browser view that neither your application nor a model can read.

    - `type: "url"`

    - `message: string`

      Plain text from the MCP server, at most 10,000 characters. Empty when the MCP server gave none. The service takes the link out of this text: a word that holds the link's host reads `[link removed]`, and the whole text reads `[link removed]` when another word holds a part of the link that can be secret. Show it as plain text. Do not turn any address in it into a clickable link.

    - `url: string or null`

      The link, an `https` address of at most 8,192 bytes on the host `bedrock-agentcore.{region}.amazonaws.com`, where `{region}` is the AWS Region in the gateway's `gateway_arn`, with no port, user name or password. Only the person who created the session can read it. Every other caller gets null: to get the link, your application must read this event while signed in as that person.

### Beta Managed Agents Bedrock MCP Elicitation Response

- `BetaManagedAgentsBedrockMCPElicitationResponse = BetaManagedAgentsBedrockMCPElicitationAccept or BetaManagedAgentsBedrockMCPElicitationDecline or BetaManagedAgentsBedrockMCPElicitationCancel`

  An answer to an MCP server's request.

  - `BetaManagedAgentsBedrockMCPElicitationAccept object`

    Send this in any of three cases: your application has completed the consent (see the parameters of `user.mcp_elicitation_response`), the person has already given the same consent at a different link, or the person needs a new link. The service then makes the tool call again with the same input, and writes no second `agent.mcp_tool_use` event. If the tool is by then removed or disabled, or the `mcp_servers` entry of that name has changed, the service does not make the call, and the tool call ends with an error result. If the first call already changed something, that change can happen twice. `accept` does not show that the consent succeeded: only the MCP server knows that, and it can ask again with a new `agent.mcp_elicitation`.

    - `type: "accept"`

  - `BetaManagedAgentsBedrockMCPElicitationDecline object`

    The person said no. The tool call ends with an error result.

    - `type: "decline"`

  - `BetaManagedAgentsBedrockMCPElicitationCancel object`

    The person left without choosing. The tool call ends with an error result.

    - `type: "cancel"`

### Beta Managed Agents Bedrock MCP Elicitation URL Request

- `BetaManagedAgentsBedrockMCPElicitationURLRequest object`

  A link that the MCP server asks the person to open. The MCP server writes both the link and the message, and the service checks the form of the link and its host, not the page that it leads to. Every AWS account shares that host, so the host does not show who made the link or where it leads. Treat the link and the message as untrusted content from the MCP server. Show the person the whole link and which MCP server asks (`mcp_server_name` on the `agent.mcp_elicitation` event). Do not fetch or open the link until the person chooses to. Open it in a browser view that neither your application nor a model can read.

  - `type: "url"`

  - `message: string`

    Plain text from the MCP server, at most 10,000 characters. Empty when the MCP server gave none. The service takes the link out of this text: a word that holds the link's host reads `[link removed]`, and the whole text reads `[link removed]` when another word holds a part of the link that can be secret. Show it as plain text. Do not turn any address in it into a clickable link.

  - `url: string or null`

    The link, an `https` address of at most 8,192 bytes on the host `bedrock-agentcore.{region}.amazonaws.com`, where `{region}` is the AWS Region in the gateway's `gateway_arn`, with no port, user name or password. Only the person who created the session can read it. Every other caller gets null: to get the link, your application must read this event while signed in as that person.

### Beta Managed Agents Bedrock Session Error Event

- `BetaManagedAgentsBedrockSessionErrorEvent object`

  An error event indicating a problem occurred during session execution.

  - `type: "session.error"`

  - `id: string`

    Unique identifier for this event.

    pattern: ^sevt_(local_)?01[1-9A-HJ-NP-Za-km-z]{22}$

  - `error: BetaManagedAgentsUnknownErrorObject or BetaManagedAgentsModelOverloadedErrorObject or BetaManagedAgentsModelRateLimitedErrorObject or 11 more`

    - `BetaManagedAgentsUnknownErrorObject object`

      An unknown or unexpected error occurred during session execution. A fallback variant; clients that don't recognize a new error code can match on `retry_status` and `message` alone.

      - `type: "unknown_error"`

      - `message: string`

        Human-readable error description.

      - `retry_status: BetaManagedAgentsRetryStatusRetrying or BetaManagedAgentsRetryStatusExhausted or BetaManagedAgentsRetryStatusTerminal`

        What the client should do next.

        - `BetaManagedAgentsRetryStatusRetrying object`

          The server is retrying automatically. Client should wait; the same error type may fire again as retrying, then once as exhausted when the retry budget runs out.

          - `type: "retrying"`

        - `BetaManagedAgentsRetryStatusExhausted object`

          This turn is dead and the session returns to idle. Client may send a new prompt. User messages that the agent has not yet read stay queued for a later turn. If the session has `async_tools` enabled, it can stay `running` with no time limit. The client can send a new prompt before it goes idle, which can end open tool calls. It can also go idle with `requires_action` if a tool call still waits on the client.

          - `type: "exhausted"`

        - `BetaManagedAgentsRetryStatusTerminal object`

          The session encountered a terminal error and will transition to `terminated` state.

          - `type: "terminal"`

    - `BetaManagedAgentsModelOverloadedErrorObject object`

      The model is currently overloaded. Emitted after automatic retries are exhausted.

      - `type: "model_overloaded_error"`

      - `message: string`

        Human-readable error description.

      - `retry_status: BetaManagedAgentsRetryStatusRetrying or BetaManagedAgentsRetryStatusExhausted or BetaManagedAgentsRetryStatusTerminal`

        What the client should do next.

        - `BetaManagedAgentsRetryStatusRetrying object`

          The server is retrying automatically. Client should wait; the same error type may fire again as retrying, then once as exhausted when the retry budget runs out.

        - `BetaManagedAgentsRetryStatusExhausted object`

          This turn is dead and the session returns to idle. Client may send a new prompt. User messages that the agent has not yet read stay queued for a later turn. If the session has `async_tools` enabled, it can stay `running` with no time limit. The client can send a new prompt before it goes idle, which can end open tool calls. It can also go idle with `requires_action` if a tool call still waits on the client.

        - `BetaManagedAgentsRetryStatusTerminal object`

          The session encountered a terminal error and will transition to `terminated` state.

    - `BetaManagedAgentsModelRateLimitedErrorObject object`

      The model request was rate-limited.

      - `type: "model_rate_limited_error"`

      - `message: string`

        Human-readable error description.

      - `retry_status: BetaManagedAgentsRetryStatusRetrying or BetaManagedAgentsRetryStatusExhausted or BetaManagedAgentsRetryStatusTerminal`

        What the client should do next.

        - `BetaManagedAgentsRetryStatusRetrying object`

          The server is retrying automatically. Client should wait; the same error type may fire again as retrying, then once as exhausted when the retry budget runs out.

        - `BetaManagedAgentsRetryStatusExhausted object`

          This turn is dead and the session returns to idle. Client may send a new prompt. User messages that the agent has not yet read stay queued for a later turn. If the session has `async_tools` enabled, it can stay `running` with no time limit. The client can send a new prompt before it goes idle, which can end open tool calls. It can also go idle with `requires_action` if a tool call still waits on the client.

        - `BetaManagedAgentsRetryStatusTerminal object`

          The session encountered a terminal error and will transition to `terminated` state.

    - `BetaManagedAgentsModelRequestFailedErrorObject object`

      A model request failed for a reason other than overload or rate-limiting.

      - `type: "model_request_failed_error"`

      - `message: string`

        Human-readable error description.

      - `retry_status: BetaManagedAgentsRetryStatusRetrying or BetaManagedAgentsRetryStatusExhausted or BetaManagedAgentsRetryStatusTerminal`

        What the client should do next.

        - `BetaManagedAgentsRetryStatusRetrying object`

          The server is retrying automatically. Client should wait; the same error type may fire again as retrying, then once as exhausted when the retry budget runs out.

        - `BetaManagedAgentsRetryStatusExhausted object`

          This turn is dead and the session returns to idle. Client may send a new prompt. User messages that the agent has not yet read stay queued for a later turn. If the session has `async_tools` enabled, it can stay `running` with no time limit. The client can send a new prompt before it goes idle, which can end open tool calls. It can also go idle with `requires_action` if a tool call still waits on the client.

        - `BetaManagedAgentsRetryStatusTerminal object`

          The session encountered a terminal error and will transition to `terminated` state.

    - `BetaManagedAgentsMCPConnectionFailedErrorObject object`

      Failed to connect to an MCP server.

      - `type: "mcp_connection_failed_error"`

      - `mcp_server_name: string`

        Name of the MCP server that failed to connect.

      - `message: string`

        Human-readable error description.

      - `retry_status: BetaManagedAgentsRetryStatusRetrying or BetaManagedAgentsRetryStatusExhausted or BetaManagedAgentsRetryStatusTerminal`

        What the client should do next.

        - `BetaManagedAgentsRetryStatusRetrying object`

          The server is retrying automatically. Client should wait; the same error type may fire again as retrying, then once as exhausted when the retry budget runs out.

        - `BetaManagedAgentsRetryStatusExhausted object`

          This turn is dead and the session returns to idle. Client may send a new prompt. User messages that the agent has not yet read stay queued for a later turn. If the session has `async_tools` enabled, it can stay `running` with no time limit. The client can send a new prompt before it goes idle, which can end open tool calls. It can also go idle with `requires_action` if a tool call still waits on the client.

        - `BetaManagedAgentsRetryStatusTerminal object`

          The session encountered a terminal error and will transition to `terminated` state.

    - `BetaManagedAgentsMCPAuthenticationFailedErrorObject object`

      Authentication to an MCP server failed.

      - `type: "mcp_authentication_failed_error"`

      - `mcp_server_name: string`

        Name of the MCP server that failed authentication.

      - `message: string`

        Human-readable error description.

      - `retry_status: BetaManagedAgentsRetryStatusRetrying or BetaManagedAgentsRetryStatusExhausted or BetaManagedAgentsRetryStatusTerminal`

        What the client should do next.

        - `BetaManagedAgentsRetryStatusRetrying object`

          The server is retrying automatically. Client should wait; the same error type may fire again as retrying, then once as exhausted when the retry budget runs out.

        - `BetaManagedAgentsRetryStatusExhausted object`

          This turn is dead and the session returns to idle. Client may send a new prompt. User messages that the agent has not yet read stay queued for a later turn. If the session has `async_tools` enabled, it can stay `running` with no time limit. The client can send a new prompt before it goes idle, which can end open tool calls. It can also go idle with `requires_action` if a tool call still waits on the client.

        - `BetaManagedAgentsRetryStatusTerminal object`

          The session encountered a terminal error and will transition to `terminated` state.

    - `BetaManagedAgentsToolUseLimitReachedErrorObject object`

      The turn stopped at one of two limits on tool use, not because a request failed. One limit is on tool-use rounds (one model response that calls tools, plus running those tools, is one round). The other is on model responses in a row that each request a single tool call and are cut off by the model's output or context limit before the call is complete. None of those calls runs. `message` states the limit that applied. The thread goes idle with `stop_reason: retries_exhausted` (a child thread then terminates); the next `user.message` starts a new turn. If the session has `async_tools` enabled, the thread can stay `running` first. It can also go idle with `requires_action`, without terminating, if a tool call still waits on the client.

      - `type: "tool_use_limit_reached_error"`

      - `message: string`

        Human-readable error description.

      - `retry_status: BetaManagedAgentsRetryStatusRetrying or BetaManagedAgentsRetryStatusExhausted or BetaManagedAgentsRetryStatusTerminal`

        What the client should do next.

        - `BetaManagedAgentsRetryStatusRetrying object`

          The server is retrying automatically. Client should wait; the same error type may fire again as retrying, then once as exhausted when the retry budget runs out.

        - `BetaManagedAgentsRetryStatusExhausted object`

          This turn is dead and the session returns to idle. Client may send a new prompt. User messages that the agent has not yet read stay queued for a later turn. If the session has `async_tools` enabled, it can stay `running` with no time limit. The client can send a new prompt before it goes idle, which can end open tool calls. It can also go idle with `requires_action` if a tool call still waits on the client.

        - `BetaManagedAgentsRetryStatusTerminal object`

          The session encountered a terminal error and will transition to `terminated` state.

    - `BetaManagedAgentsCompactionLimitReachedErrorObject object`

      The turn stopped because the context was compacted the maximum number of times in a row without the model producing a message or a tool call, not because a request failed. The thread goes idle with `stop_reason: retries_exhausted` (a child thread then terminates); the next `user.message` starts a new turn. If the session has `async_tools` enabled, the thread can stay `running` first. It can also go idle with `requires_action`, without terminating, if a tool call still waits on the client.

      - `type: "compaction_limit_reached_error"`

      - `message: string`

        Human-readable error description.

      - `retry_status: BetaManagedAgentsRetryStatusRetrying or BetaManagedAgentsRetryStatusExhausted or BetaManagedAgentsRetryStatusTerminal`

        What the client should do next.

        - `BetaManagedAgentsRetryStatusRetrying object`

          The server is retrying automatically. Client should wait; the same error type may fire again as retrying, then once as exhausted when the retry budget runs out.

        - `BetaManagedAgentsRetryStatusExhausted object`

          This turn is dead and the session returns to idle. Client may send a new prompt. User messages that the agent has not yet read stay queued for a later turn. If the session has `async_tools` enabled, it can stay `running` with no time limit. The client can send a new prompt before it goes idle, which can end open tool calls. It can also go idle with `requires_action` if a tool call still waits on the client.

        - `BetaManagedAgentsRetryStatusTerminal object`

          The session encountered a terminal error and will transition to `terminated` state.

    - `BetaManagedAgentsS3AccessDeniedErrorObject object`

      S3 refused the sandbox's execution role, or the bucket does not belong to the account that created the session. No tool runs in the sandbox until it starts successfully.

      - `type: "s3_access_denied_error"`

      - `message: string`

        Human-readable error description.

      - `path: string or null`

        The `mount_path` of the entry that failed. Null when it could not be identified.

      - `retry_status: BetaManagedAgentsRetryStatusRetrying or BetaManagedAgentsRetryStatusExhausted or BetaManagedAgentsRetryStatusTerminal`

        What the client should do next. Always `exhausted`. Fix the cause before trying again. This error can end a running turn with the stop reason `retries_exhausted`. To retry, send a new message, which tries the mounts and copies again. Messages the session already accepted are kept, so do not send them again. If the session is already idle, it keeps its stop reason, and no `session.status_idle` event follows.

        - `BetaManagedAgentsRetryStatusRetrying object`

          The server is retrying automatically. Client should wait; the same error type may fire again as retrying, then once as exhausted when the retry budget runs out.

        - `BetaManagedAgentsRetryStatusExhausted object`

          This turn is dead and the session returns to idle. Client may send a new prompt. User messages that the agent has not yet read stay queued for a later turn. If the session has `async_tools` enabled, it can stay `running` with no time limit. The client can send a new prompt before it goes idle, which can end open tool calls. It can also go idle with `requires_action` if a tool call still waits on the client.

        - `BetaManagedAgentsRetryStatusTerminal object`

          The session encountered a terminal error and will transition to `terminated` state.

    - `BetaManagedAgentsS3NotFoundErrorObject object`

      The bucket of a mount, or the object of a copy, does not exist. No tool runs in the sandbox until it starts successfully.

      - `type: "s3_not_found_error"`

      - `message: string`

        Human-readable error description.

      - `path: string or null`

        The `mount_path` of the entry that failed. Null when it could not be identified.

      - `retry_status: BetaManagedAgentsRetryStatusRetrying or BetaManagedAgentsRetryStatusExhausted or BetaManagedAgentsRetryStatusTerminal`

        What the client should do next. Always `exhausted`. Fix the cause before trying again. This error can end a running turn with the stop reason `retries_exhausted`. To retry, send a new message, which tries the mounts and copies again. Messages the session already accepted are kept, so do not send them again. If the session is already idle, it keeps its stop reason, and no `session.status_idle` event follows.

        - `BetaManagedAgentsRetryStatusRetrying object`

          The server is retrying automatically. Client should wait; the same error type may fire again as retrying, then once as exhausted when the retry budget runs out.

        - `BetaManagedAgentsRetryStatusExhausted object`

          This turn is dead and the session returns to idle. Client may send a new prompt. User messages that the agent has not yet read stay queued for a later turn. If the session has `async_tools` enabled, it can stay `running` with no time limit. The client can send a new prompt before it goes idle, which can end open tool calls. It can also go idle with `requires_action` if a tool call still waits on the client.

        - `BetaManagedAgentsRetryStatusTerminal object`

          The session encountered a terminal error and will transition to `terminated` state.

    - `BetaManagedAgentsS3MountErrorObject object`

      A mount failed, and no more specific error type describes the cause. It can also be sent, with a null `path`, when the sandbox is not ready in time. No tool runs in the sandbox until it starts successfully.

      - `type: "s3_mount_error"`

      - `message: string`

        Human-readable error description.

      - `path: string or null`

        The `mount_path` of the entry that failed. Null when it could not be identified.

      - `retry_status: BetaManagedAgentsRetryStatusRetrying or BetaManagedAgentsRetryStatusExhausted or BetaManagedAgentsRetryStatusTerminal`

        What the client should do next. Always `exhausted`. Fix the cause, if there is one, before trying again. This error can end a running turn with the stop reason `retries_exhausted`. To retry, send a new message, which tries the mounts and copies again. Messages the session already accepted are kept, so do not send them again. If the session is already idle, it keeps its stop reason, and no `session.status_idle` event follows. If the sandbox stopped while a tool call was running and the retry fails too, create a new session.

        - `BetaManagedAgentsRetryStatusRetrying object`

          The server is retrying automatically. Client should wait; the same error type may fire again as retrying, then once as exhausted when the retry budget runs out.

        - `BetaManagedAgentsRetryStatusExhausted object`

          This turn is dead and the session returns to idle. Client may send a new prompt. User messages that the agent has not yet read stay queued for a later turn. If the session has `async_tools` enabled, it can stay `running` with no time limit. The client can send a new prompt before it goes idle, which can end open tool calls. It can also go idle with `requires_action` if a tool call still waits on the client.

        - `BetaManagedAgentsRetryStatusTerminal object`

          The session encountered a terminal error and will transition to `terminated` state.

    - `BetaManagedAgentsS3CopyErrorObject object`

      A copy failed, and no more specific error type describes the cause. An object over the `s3_object` size limits is one such cause. No tool runs in the sandbox until it starts successfully.

      - `type: "s3_copy_error"`

      - `message: string`

        Human-readable error description.

      - `path: string or null`

        The `mount_path` of the entry that failed. Null when it could not be identified.

      - `retry_status: BetaManagedAgentsRetryStatusRetrying or BetaManagedAgentsRetryStatusExhausted or BetaManagedAgentsRetryStatusTerminal`

        What the client should do next. Always `exhausted`. Fix the cause before trying again. This error can end a running turn with the stop reason `retries_exhausted`. To retry, send a new message, which tries the mounts and copies again. Messages the session already accepted are kept, so do not send them again. If the session is already idle, it keeps its stop reason, and no `session.status_idle` event follows.

        - `BetaManagedAgentsRetryStatusRetrying object`

          The server is retrying automatically. Client should wait; the same error type may fire again as retrying, then once as exhausted when the retry budget runs out.

        - `BetaManagedAgentsRetryStatusExhausted object`

          This turn is dead and the session returns to idle. Client may send a new prompt. User messages that the agent has not yet read stay queued for a later turn. If the session has `async_tools` enabled, it can stay `running` with no time limit. The client can send a new prompt before it goes idle, which can end open tool calls. It can also go idle with `requires_action` if a tool call still waits on the client.

        - `BetaManagedAgentsRetryStatusTerminal object`

          The session encountered a terminal error and will transition to `terminated` state.

    - `BetaManagedAgentsMountPathConflictErrorObject object`

      The `mount_path` of an `s3_mount` or `s3_object` is at, above, or under a mount the sandbox already holds. An `s3_object` under storage kept for this session alone, such as AgentCore session storage, is not a conflict. A retry cannot clear the conflict: create a new session with another path, or change the sandbox.

      - `type: "mount_path_conflict_error"`

      - `message: string`

        Human-readable error description.

      - `path: string or null`

        The `mount_path` of the entry that failed. Null when it could not be identified.

      - `retry_status: BetaManagedAgentsRetryStatusRetrying or BetaManagedAgentsRetryStatusExhausted or BetaManagedAgentsRetryStatusTerminal`

        What the client should do next. Always `exhausted`. Create a new session with another path, or change the sandbox. This error can end a running turn with the stop reason `retries_exhausted`. If the session is already idle, it keeps its stop reason, and no `session.status_idle` event follows.

        - `BetaManagedAgentsRetryStatusRetrying object`

          The server is retrying automatically. Client should wait; the same error type may fire again as retrying, then once as exhausted when the retry budget runs out.

        - `BetaManagedAgentsRetryStatusExhausted object`

          This turn is dead and the session returns to idle. Client may send a new prompt. User messages that the agent has not yet read stay queued for a later turn. If the session has `async_tools` enabled, it can stay `running` with no time limit. The client can send a new prompt before it goes idle, which can end open tool calls. It can also go idle with `requires_action` if a tool call still waits on the client.

        - `BetaManagedAgentsRetryStatusTerminal object`

          The session encountered a terminal error and will transition to `terminated` state.

    - `BetaManagedAgentsWorkingDirectoryErrorObject object`

      `working_directory` does not exist, and the user the session's tools run as may not create it. A retry cannot clear it: create a new session with another path, or change the sandbox.

      - `type: "working_directory_error"`

      - `message: string`

        Human-readable error description.

      - `path: string or null`

        The session's `working_directory`. Null when it could not be identified.

      - `retry_status: BetaManagedAgentsRetryStatusRetrying or BetaManagedAgentsRetryStatusExhausted or BetaManagedAgentsRetryStatusTerminal`

        What the client should do next. Always `exhausted`. Create a new session with another path, or change the sandbox. This error can end a running turn with the stop reason `retries_exhausted`. If the session is already idle, it keeps its stop reason, and no `session.status_idle` event follows.

        - `BetaManagedAgentsRetryStatusRetrying object`

          The server is retrying automatically. Client should wait; the same error type may fire again as retrying, then once as exhausted when the retry budget runs out.

        - `BetaManagedAgentsRetryStatusExhausted object`

          This turn is dead and the session returns to idle. Client may send a new prompt. User messages that the agent has not yet read stay queued for a later turn. If the session has `async_tools` enabled, it can stay `running` with no time limit. The client can send a new prompt before it goes idle, which can end open tool calls. It can also go idle with `requires_action` if a tool call still waits on the client.

        - `BetaManagedAgentsRetryStatusTerminal object`

          The session encountered a terminal error and will transition to `terminated` state.

  - `processed_at: string`

    Timestamp when the error occurred.

    format: date-time

### Beta Managed Agents Bedrock Session Event

- `BetaManagedAgentsBedrockSessionEvent = BetaManagedAgentsBedrockUserMessageEvent or BetaManagedAgentsBedrockUserInterruptEvent or BetaManagedAgentsBedrockUserToolConfirmationEvent or 34 more`

  Union type for all event types in a session on Amazon Bedrock.

  - `BetaManagedAgentsBedrockUserMessageEvent object`

    A user message event in the session conversation.

    - `type: "user.message"`

    - `id: string`

      Unique identifier for this event.

      pattern: ^sevt_(local_)?01[1-9A-HJ-NP-Za-km-z]{22}$

    - `content: array of BetaManagedAgentsTextBlock or BetaManagedAgentsImageBlock or BetaManagedAgentsDocumentBlock or BetaManagedAgentsRedactedBlock`

      Array of content blocks comprising the user message.

      - `BetaManagedAgentsTextBlock object`

        Regular text content.

        - `type: "text"`

        - `text: string`

          The text content.

          minLength: 1

      - `BetaManagedAgentsImageBlock object`

        Image content specified directly as base64 data or as a reference via a URL.

        - `type: "image"`

        - `source: BetaManagedAgentsBase64ImageSource or BetaManagedAgentsURLImageSource or BetaManagedAgentsFileImageSource`

          The source of the image data.

          - `BetaManagedAgentsBase64ImageSource object`

            Base64-encoded image data.

            - `type: "base64"`

            - `data: string`

              Base64-encoded image data.

              minLength: 1

            - `media_type: string`

              MIME type of the image (e.g., "image/png", "image/jpeg", "image/gif", "image/webp").

              minLength: 1

          - `BetaManagedAgentsURLImageSource object`

            Image referenced by URL.

            - `type: "url"`

            - `url: string`

              URL of the image to fetch.

              minLength: 1

          - `BetaManagedAgentsFileImageSource object`

            Image referenced by file ID.

            - `type: "file"`

            - `file_id: string`

              ID of a previously uploaded file.

              minLength: 1

      - `BetaManagedAgentsDocumentBlock object`

        Document content, either specified directly as base64 data, as text, or as a reference via a URL.

        - `type: "document"`

        - `source: BetaManagedAgentsBase64DocumentSource or BetaManagedAgentsPlainTextDocumentSource or BetaManagedAgentsURLDocumentSource or BetaManagedAgentsFileDocumentSource`

          The source of the document data.

          - `BetaManagedAgentsBase64DocumentSource object`

            Base64-encoded document data.

            - `type: "base64"`

            - `data: string`

              Base64-encoded document data.

              minLength: 1

            - `media_type: string`

              MIME type of the document (e.g., "application/pdf").

              minLength: 1

          - `BetaManagedAgentsPlainTextDocumentSource object`

            Plain text document content.

            - `type: "text"`

            - `data: string`

              The plain text content.

              minLength: 1

            - `media_type: "text/plain"`

              MIME type of the text content. Must be "text/plain".

          - `BetaManagedAgentsURLDocumentSource object`

            Document referenced by URL.

            - `type: "url"`

            - `url: string`

              URL of the document to fetch.

              minLength: 1

          - `BetaManagedAgentsFileDocumentSource object`

            Document referenced by file ID.

            - `type: "file"`

            - `file_id: string`

              ID of a previously uploaded file.

              minLength: 1

        - `context: optional string or null`

          Additional context about the document for the model.

        - `title: optional string or null`

          The title of the document.

      - `BetaManagedAgentsRedactedBlock object`

        Placeholder for content withheld by Anthropic model policy.

        - `type: "redacted"`

    - `sent_by: BetaManagedAgentsCallerIdentity or null`

      The caller that sent this event. Null when no sender was recorded.

      - `BetaManagedAgentsPersonActor object`

        A person who signed in through an identity provider.

        - `type: "person_actor"`

        - `issuer: string`

          The person's identity provider.

          maxLength: 512

        - `subject: string`

          The person's subject at that identity provider.

          maxLength: 1024

      - `BetaManagedAgentsRoleActor object`

        An IAM role.

        - `type: "role_actor"`

        - `arn: string`

          The IAM role's ARN.

          maxLength: 768

        - `role_id: string`

          The IAM role's unique ID.

          maxLength: 128

      - `BetaManagedAgentsIAMUserActor object`

        An IAM user.

        - `type: "iam_user_actor"`

        - `arn: string`

          The IAM user's ARN at the time of the request. Renaming the user changes its ARN and not its ID.

          maxLength: 768

        - `iam_user_id: string`

          The IAM user's unique ID.

          maxLength: 128

      - `BetaManagedAgentsRootUserActor object`

        The root user of an AWS account.

        - `type: "root_user_actor"`

        - `arn: string`

          The root user's ARN.

          maxLength: 768

    - `processed_at: optional string`

      Timestamp when the agent finished processing this message. Omitted while the event is queued.

      format: date-time

  - `BetaManagedAgentsBedrockUserInterruptEvent object`

    An interrupt event that pauses agent execution and returns control to the user.

    - `type: "user.interrupt"`

    - `id: string`

      Unique identifier for this event.

      pattern: ^sevt_(local_)?01[1-9A-HJ-NP-Za-km-z]{22}$

    - `sent_by: BetaManagedAgentsCallerIdentity or null`

      The caller that sent this event. Null when no sender was recorded.

    - `processed_at: optional string`

      Timestamp when the interrupt was processed. Omitted while the event is queued.

      format: date-time

    - `session_thread_id: optional string`

      If absent, interrupts every non-archived thread in a multiagent session (or the primary alone in a single-agent session). If present, interrupts only the named thread.

      pattern: ^sthr_(local_)?01[1-9A-HJ-NP-Za-km-z]{22}$

  - `BetaManagedAgentsBedrockUserToolConfirmationEvent object`

    A tool confirmation event that approves or denies a pending tool execution.

    - `type: "user.tool_confirmation"`

    - `id: string`

      Unique identifier for this event.

      pattern: ^sevt_(local_)?01[1-9A-HJ-NP-Za-km-z]{22}$

    - `result: "allow" or "deny"`

      The confirmation result: 'allow' or 'deny'.

      - `"allow"`

      - `"deny"`

    - `sent_by: BetaManagedAgentsCallerIdentity or null`

      The caller that sent this event. Null when no sender was recorded.

    - `tool_use_id: string`

      The id of the `agent.tool_use`, `agent.mcp_tool_use` or `agent.custom_tool_use` event this confirmation answers. That event has `evaluated_permission` `ask`. A `session.status_idle` event's `stop_reason.event_ids` field can also list the id, but that event can come much later, or never.

      pattern: ^(sevt_|toolu_)[A-Za-z0-9_-]+$

    - `deny_message: optional string`

      Message providing context for a 'deny' decision.

    - `processed_at: optional string`

      Timestamp when the confirmation was processed. Omitted while the event is queued.

      format: date-time

    - `session_thread_id: optional string`

      Set by the server to the subagent thread this confirmation was routed to. Omitted when it was routed to the primary thread.

      pattern: ^sthr_(local_)?01[1-9A-HJ-NP-Za-km-z]{22}$

  - `BetaManagedAgentsBedrockUserCustomToolResultEvent object`

    Event sent by the client providing the result of a custom tool execution.

    - `type: "user.custom_tool_result"`

    - `id: string`

      Unique identifier for this event.

      pattern: ^sevt_(local_)?01[1-9A-HJ-NP-Za-km-z]{22}$

    - `custom_tool_use_id: string`

      The id of the `agent.custom_tool_use` event this result corresponds to. A `session.status_idle` event's `stop_reason.event_ids` field can also list the id, but that event can come much later, or never.

    - `sent_by: BetaManagedAgentsCallerIdentity or null`

      The caller that sent this event. Null when no sender was recorded.

    - `content: optional array of BetaManagedAgentsTextBlock or BetaManagedAgentsImageBlock or BetaManagedAgentsDocumentBlock or BetaManagedAgentsSearchResultBlock`

      The result content returned by the tool.

      - `BetaManagedAgentsTextBlock object`

        Regular text content.

      - `BetaManagedAgentsImageBlock object`

        Image content specified directly as base64 data or as a reference via a URL.

      - `BetaManagedAgentsDocumentBlock object`

        Document content, either specified directly as base64 data, as text, or as a reference via a URL.

      - `BetaManagedAgentsSearchResultBlock object`

        A block containing a web search result.

        - `type: "search_result"`

        - `citations: BetaManagedAgentsSearchResultCitations`

          Citation settings for this search result.

          - `enabled: boolean`

            Whether citations are enabled for this search result.

        - `content: array of BetaManagedAgentsSearchResultContent`

          Array of text content blocks from the search result.

          - `type: "text"`

          - `text: string`

            The text content.

            minLength: 1

        - `source: string`

          The URL source of the search result.

          minLength: 1

        - `title: string`

          The title of the search result.

          minLength: 1

    - `is_error: optional boolean`

      Whether the tool execution resulted in an error.

    - `processed_at: optional string`

      Timestamp when this result was processed. Omitted while the event is queued.

      format: date-time

    - `session_thread_id: optional string`

      Set by the server to the subagent thread this result was routed to. Omitted when it was routed to the primary thread.

      pattern: ^sthr_(local_)?01[1-9A-HJ-NP-Za-km-z]{22}$

  - `BetaManagedAgentsBedrockUserDefineOutcomeEvent object`

    A stored `user.define_outcome` event. It holds the server-generated `outcome_id` that the `span.outcome_evaluation_*` events reference. Amazon Bedrock does not support outcomes: a request that sends this event fails with a 400 error. When the error has details, `error.details.error_code` is `feature_unsupported_on_platform`.

    - `type: "user.define_outcome"`

    - `id: string`

      Unique identifier for this event.

      pattern: ^sevt_(local_)?01[1-9A-HJ-NP-Za-km-z]{22}$

    - `description: string`

      What the agent should produce. Copied from the input event.

    - `max_iterations: number or null`

      Evaluate-then-revise cycles before giving up. Null when the input event set none.

      format: int32

    - `outcome_id: string`

      Server-generated `outc_` ID for this outcome. Referenced by `span.outcome_evaluation_*` events and the session's `outcome_evaluations` list.

      pattern: ^outc_(local_)?01[1-9A-HJ-NP-Za-km-z]{22}$

    - `processed_at: string`

      The arrival time while the outcome waits, then the time the server processed the event.

      format: date-time

    - `rubric: BetaManagedAgentsFileRubric or BetaManagedAgentsTextRubric`

      How to grade the outcome.

      - `BetaManagedAgentsFileRubric object`

        Rubric referenced by a file uploaded via the Files API.

        - `type: "file"`

        - `file_id: string`

          ID of the rubric file.

      - `BetaManagedAgentsTextRubric object`

        Rubric content provided inline as text.

        - `type: "text"`

        - `content: string`

          Rubric content. Plain text or markdown — the grader treats it as freeform text.

    - `sent_by: BetaManagedAgentsCallerIdentity or null`

      The caller that sent this event. Null when no sender was recorded.

  - `BetaManagedAgentsUserToolResultEvent object`

    Event sent by the client providing the result of an agent-toolset tool execution. Only valid on `self_hosted` environments, where sandbox-routed tools are executed by the client rather than the server.

    - `type: "user.tool_result"`

    - `id: string`

      Unique identifier for this event.

    - `tool_use_id: string`

      The id of the `agent.tool_use` event this result corresponds to, which can be found in the last `session.status_idle` [event's](https://platform.claude.com/docs/en/api/beta/sessions/events/list?sdk=http#beta_managed_agents_session_requires_action.event_ids) `stop_reason.event_ids` field. If the session has `async_tools` enabled, the session may never enter the idle state, so watch for `agent.tool_use` events and not session status. Run a call only if its `evaluated_permission` is `allow`, or after a `user.tool_confirmation` allows it.

    - `content: optional array of BetaManagedAgentsTextBlock or BetaManagedAgentsImageBlock or BetaManagedAgentsDocumentBlock or BetaManagedAgentsSearchResultBlock`

      The result content returned by the tool.

      - `BetaManagedAgentsTextBlock object`

        Regular text content.

      - `BetaManagedAgentsImageBlock object`

        Image content specified directly as base64 data or as a reference via a URL.

      - `BetaManagedAgentsDocumentBlock object`

        Document content, either specified directly as base64 data, as text, or as a reference via a URL.

      - `BetaManagedAgentsSearchResultBlock object`

        A block containing a web search result.

    - `is_error: optional boolean or null`

      Whether the tool execution resulted in an error.

    - `processed_at: optional string or null`

      Timestamp when this result was processed.

      format: date-time

    - `session_thread_id: optional string or null`

      Set by the server to the subagent thread this result was routed to. Omitted when it was routed to the primary thread.

  - `BetaManagedAgentsBedrockSystemMessageEvent object`

    A mid-conversation system message event. Carries system-role content that is appended to the session as a `role: "system"` turn.

    - `type: "system.message"`

    - `id: string`

      Unique identifier for this event.

      pattern: ^sevt_(local_)?01[1-9A-HJ-NP-Za-km-z]{22}$

    - `content: array of BetaManagedAgentsSystemContentBlock`

      System content blocks. Text-only.

      - `type: "text"`

      - `text: string`

        The text content.

        minLength: 1

    - `sent_by: BetaManagedAgentsCallerIdentity or null`

      The caller that sent this event. Null when no sender was recorded.

    - `processed_at: optional string`

      Timestamp when this system message was processed. Omitted while the event is queued.

      format: date-time

  - `BetaManagedAgentsAgentCustomToolUseEvent object`

    Event emitted when the agent calls a custom tool. When `evaluated_permission` is present, act on it as soon as this event arrives, without waiting for `session.status_idle`: on `allow`, run the tool and send `user.custom_tool_result`; on `ask`, send `user.tool_confirmation`; on `deny`, do not run the tool. The session stays `running` while it has other work to do, so an idle event for this call can come much later, or never. When `evaluated_permission` is absent, no decision is shown and the server may have refused the call: run it only once a `session.status_idle` lists its id in `stop_reason.event_ids`, even if that takes a long time or never happens. In either case, the server can close a call before the client answers it, for example at an interrupt: a result for this event's id that the client did not send then appears on the thread that made the call. The call is then over: do not start the tool, stop it if it is running, and send nothing more for this id.

    - `type: "agent.custom_tool_use"`

    - `id: string`

      Unique identifier for this event.

    - `input: map[unknown]`

      Input parameters for the tool call.

    - `name: string`

      Name of the custom tool being called.

    - `processed_at: string`

      Timestamp when this tool use was processed.

      format: date-time

    - `evaluated_permission: optional BetaManagedAgentsAgentEvaluatedPermission`

      The server's permission decision for this call. allow: the call waits for the client to run the tool and send `user.custom_tool_result`. ask: the call waits for a `user.tool_confirmation` naming this event's id; if the client allows the call, it then runs the tool and sends `user.custom_tool_result` for the same id, and no new `agent.custom_tool_use` event comes for it. deny: the call is not for the client to run; the server closes it with an error result itself, and any result the client sends for this id has no effect. Can be absent, for example on events recorded before custom tools carried a permission policy. An absent value is not a decision, and the server may have refused the call: run such a call only once a `session.status_idle` lists its id in `stop_reason.event_ids`. If `evaluated_permission` is present, do not wait for an idle event.

      - `"allow"`

      - `"ask"`

      - `"deny"`

    - `evaluation: optional BetaManagedAgentsAgentToolEvaluation`

      Which resolved permission_policy produced evaluated_permission: always_allow, always_ask, or auto (with the server's per-invocation judgement). Absent when evaluated_permission is absent, and when the server refused the call before any policy applied (for example, the tool was removed from the session); such a refusal has evaluated_permission deny.

      - `BetaManagedAgentsAgentToolEvaluationAlwaysAllow object`

        The resolved permission_policy was always_allow; accompanies evaluated_permission "allow".

        - `type: "always_allow"`

      - `BetaManagedAgentsAgentToolEvaluationAlwaysAsk object`

        The resolved permission_policy was always_ask; accompanies evaluated_permission "ask".

        - `type: "always_ask"`

      - `BetaManagedAgentsAgentToolEvaluationAuto object`

        The resolved permission_policy was auto: the server judged this invocation individually.

        - `type: "auto"`

        - `evaluated_permission: BetaManagedAgentsAgentAutoEvaluatedPermission`

          The server's judgement for this invocation.

          - `BetaManagedAgentsAgentAutoEvaluatedPermissionAllow object`

            The server judged the invocation safe to execute without client approval.

            - `type: "allow"`

          - `BetaManagedAgentsAgentAutoEvaluatedPermissionAsk object`

            The server reached no judgement; the invocation is held for client approval.

            - `type: "ask"`

            - `reason_code: string`

              The judgement's grounds in registry-bound terms, for client branching and audit rather than end-user display. Open registry; currently "indeterminate" (no judgement was reached). Clients must tolerate values outside this set.

              maxLength: 64

          - `BetaManagedAgentsAgentAutoEvaluatedPermissionDeny object`

            The server judged the invocation high-risk, or reached no judgement and did not hold it for client approval (for example, because the organization is out of credits or has reached a spend limit): it is not executed, and an error tool result is appended in its place.

            - `type: "deny"`

            - `reason_code: string`

              The judgement's grounds in registry-bound terms. Open registry; currently "high_risk" (judged high-risk; the call does not run) and "indeterminate" (no judgement was reached; the call does not run). Clients must tolerate values outside this set.

              maxLength: 64

    - `session_thread_id: optional string or null`

      When set, this event was cross-posted from a subagent's thread to surface its custom tool use on the primary thread's stream. Empty on the thread's own events. Informational only: the server routes the matching `user.custom_tool_result` by `custom_tool_use_id`, so clients do not send it back.

  - `BetaManagedAgentsAgentMessageEvent object`

    An agent response event in the session conversation.

    - `type: "agent.message"`

    - `id: string`

      Unique identifier for this event.

    - `content: array of BetaManagedAgentsTextBlock or BetaManagedAgentsRedactedBlock`

      Array of text blocks comprising the agent response.

      - `BetaManagedAgentsTextBlock object`

        Regular text content.

      - `BetaManagedAgentsRedactedBlock object`

        Placeholder for content withheld by Anthropic model policy.

    - `processed_at: string`

      Timestamp when this response was generated.

      format: date-time

  - `BetaManagedAgentsAgentThinkingEvent object`

    Indicates the agent is making forward progress via extended thinking. A progress signal, not a content carrier.

    - `type: "agent.thinking"`

    - `id: string`

      Unique identifier for this event.

    - `processed_at: string`

      Timestamp when this thinking was produced.

      format: date-time

  - `BetaManagedAgentsAgentMCPToolUseEvent object`

    Event emitted when the agent invokes a tool provided by an MCP server.

    - `type: "agent.mcp_tool_use"`

    - `id: string`

      Unique identifier for this event.

    - `input: map[unknown]`

      Input parameters for the tool call.

    - `mcp_server_name: string`

      Name of the MCP server providing the tool.

    - `name: string`

      Name of the MCP tool being used.

    - `processed_at: string`

      Timestamp when this event was processed.

      format: date-time

    - `evaluated_permission: optional BetaManagedAgentsAgentEvaluatedPermission`

      The evaluated permission policy for this tool invocation.

    - `evaluation: optional BetaManagedAgentsAgentToolEvaluation`

      Which resolved permission_policy produced evaluated_permission: always_allow, always_ask, or auto (with the server's per-invocation judgement). Absent only when the server refused the call before any policy applied (for example, the named tool is not enabled in the session); such a refusal has evaluated_permission deny. An event recorded before this field existed reads as the arm its evaluated_permission implies (always_allow for allow, always_ask for ask).

    - `session_thread_id: optional string or null`

      When set, this event was cross-posted from a subagent's thread to surface its permission request on the primary thread's stream. Empty on the thread's own events. Informational only: the server routes the matching `user.tool_confirmation` by `tool_use_id`, so clients do not send it back.

  - `BetaManagedAgentsBedrockAgentMCPToolResultEvent object`

    Event representing the result of an MCP tool execution.

    - `type: "agent.mcp_tool_result"`

    - `id: string`

      Unique identifier for this event.

      pattern: ^sevt_(local_)?01[1-9A-HJ-NP-Za-km-z]{22}$

    - `content: array of BetaManagedAgentsTextBlock or BetaManagedAgentsImageBlock or BetaManagedAgentsDocumentBlock or BetaManagedAgentsSearchResultBlock`

      The result content returned by the tool.

      - `BetaManagedAgentsTextBlock object`

        Regular text content.

      - `BetaManagedAgentsImageBlock object`

        Image content specified directly as base64 data or as a reference via a URL.

      - `BetaManagedAgentsDocumentBlock object`

        Document content, either specified directly as base64 data, as text, or as a reference via a URL.

      - `BetaManagedAgentsSearchResultBlock object`

        A block containing a web search result.

    - `is_error: boolean`

      Whether the tool execution resulted in an error.

    - `mcp_tool_use_id: string`

      The id of the `agent.mcp_tool_use` event this result corresponds to.

      pattern: ^sevt_(local_)?01[1-9A-HJ-NP-Za-km-z]{22}$

    - `processed_at: string or null`

      Timestamp when this event was processed. Null while the result is queued.

      format: date-time

  - `BetaManagedAgentsAgentToolUseEvent object`

    Event emitted when the agent invokes a built-in agent tool.

    - `type: "agent.tool_use"`

    - `id: string`

      Unique identifier for this event.

    - `input: map[unknown]`

      Input parameters for the tool call.

    - `name: string`

      Name of the agent tool being used.

    - `processed_at: string`

      Timestamp when this event was processed.

      format: date-time

    - `evaluated_permission: optional BetaManagedAgentsAgentEvaluatedPermission`

      The evaluated permission policy for this tool invocation.

    - `evaluation: optional BetaManagedAgentsAgentToolEvaluation`

      Which resolved permission_policy produced evaluated_permission: always_allow, always_ask, or auto (with the server's per-invocation judgement). Absent only when the server refused the call before any policy applied (for example, the named tool is not enabled in the session); such a refusal has evaluated_permission deny. An event recorded before this field existed reads as the arm its evaluated_permission implies (always_allow for allow, always_ask for ask).

    - `session_thread_id: optional string or null`

      When set, this event was cross-posted from a subagent's thread to surface its permission request on the primary thread's stream. Empty on the thread's own events. Informational only: the server routes the matching `user.tool_confirmation` or `user.tool_result` by `tool_use_id`, so clients do not send it back.

  - `BetaManagedAgentsBedrockAgentToolResultEvent object`

    The result of a tool call that the service ran or ended itself, such as a memory tool call, or a built-in tool call that was interrupted or denied. A call that goes to the sandbox normally gets a `user.tool_result` event instead, even when the sandbox does not start or stops answering. Clients cannot send either event.

    - `type: "agent.tool_result"`

    - `id: string`

      Unique identifier for this event.

      pattern: ^sevt_(local_)?01[1-9A-HJ-NP-Za-km-z]{22}$

    - `content: array of BetaManagedAgentsTextBlock or BetaManagedAgentsImageBlock or BetaManagedAgentsDocumentBlock or BetaManagedAgentsSearchResultBlock`

      The result content returned by the tool.

      - `BetaManagedAgentsTextBlock object`

        Regular text content.

      - `BetaManagedAgentsImageBlock object`

        Image content specified directly as base64 data or as a reference via a URL.

      - `BetaManagedAgentsDocumentBlock object`

        Document content, either specified directly as base64 data, as text, or as a reference via a URL.

      - `BetaManagedAgentsSearchResultBlock object`

        A block containing a web search result.

    - `is_error: boolean`

      Whether the tool execution resulted in an error.

    - `processed_at: string or null`

      Timestamp when this event was processed. Null while the result is queued.

      format: date-time

    - `tool_use_id: string`

      The id of the `agent.tool_use` event this result corresponds to.

      pattern: ^sevt_(local_)?01[1-9A-HJ-NP-Za-km-z]{22}$

  - `BetaManagedAgentsAgentThreadMessageReceivedEvent object`

    Delivery event written to the target thread's input stream when an agent-to-agent message arrives.

    - `type: "agent.thread_message_received"`

    - `id: string`

      Unique identifier for this event.

    - `content: array of BetaManagedAgentsTextBlock or BetaManagedAgentsImageBlock or BetaManagedAgentsDocumentBlock or BetaManagedAgentsRedactedBlock`

      Message content blocks.

      - `BetaManagedAgentsTextBlock object`

        Regular text content.

      - `BetaManagedAgentsImageBlock object`

        Image content specified directly as base64 data or as a reference via a URL.

      - `BetaManagedAgentsDocumentBlock object`

        Document content, either specified directly as base64 data, as text, or as a reference via a URL.

      - `BetaManagedAgentsRedactedBlock object`

        Placeholder for content withheld by Anthropic model policy.

    - `from_session_thread_id: string`

      Public `sthr_` ID of the thread that sent the message.

    - `processed_at: string`

      Timestamp when the message was received.

      format: date-time

    - `from_agent_name: optional string or null`

      Name of the callable agent this message came from. Absent when received from the primary agent.

  - `BetaManagedAgentsAgentThreadMessageSentEvent object`

    Observability event emitted to the sender's output stream when an agent-to-agent message is sent.

    - `type: "agent.thread_message_sent"`

    - `id: string`

      Unique identifier for this event.

    - `content: array of BetaManagedAgentsTextBlock or BetaManagedAgentsImageBlock or BetaManagedAgentsDocumentBlock or BetaManagedAgentsRedactedBlock`

      Message content blocks.

      - `BetaManagedAgentsTextBlock object`

        Regular text content.

      - `BetaManagedAgentsImageBlock object`

        Image content specified directly as base64 data or as a reference via a URL.

      - `BetaManagedAgentsDocumentBlock object`

        Document content, either specified directly as base64 data, as text, or as a reference via a URL.

      - `BetaManagedAgentsRedactedBlock object`

        Placeholder for content withheld by Anthropic model policy.

    - `processed_at: string`

      Timestamp when the message was sent.

      format: date-time

    - `to_session_thread_id: string`

      Public `sthr_` ID of the thread the message was sent to.

    - `to_agent_name: optional string or null`

      Name of the callable agent this message was sent to. Absent when sent to the primary agent.

  - `BetaManagedAgentsAgentThreadContextCompactedEvent object`

    Indicates that context compaction (summarization) occurred during the session.

    - `type: "agent.thread_context_compacted"`

    - `id: string`

      Unique identifier for this event.

    - `processed_at: string`

      Timestamp when compaction was processed.

      format: date-time

  - `BetaManagedAgentsBedrockSessionErrorEvent object`

    An error event indicating a problem occurred during session execution.

    - `type: "session.error"`

    - `id: string`

      Unique identifier for this event.

      pattern: ^sevt_(local_)?01[1-9A-HJ-NP-Za-km-z]{22}$

    - `error: BetaManagedAgentsUnknownErrorObject or BetaManagedAgentsModelOverloadedErrorObject or BetaManagedAgentsModelRateLimitedErrorObject or 11 more`

      - `BetaManagedAgentsUnknownErrorObject object`

        An unknown or unexpected error occurred during session execution. A fallback variant; clients that don't recognize a new error code can match on `retry_status` and `message` alone.

        - `type: "unknown_error"`

        - `message: string`

          Human-readable error description.

        - `retry_status: BetaManagedAgentsRetryStatusRetrying or BetaManagedAgentsRetryStatusExhausted or BetaManagedAgentsRetryStatusTerminal`

          What the client should do next.

          - `BetaManagedAgentsRetryStatusRetrying object`

            The server is retrying automatically. Client should wait; the same error type may fire again as retrying, then once as exhausted when the retry budget runs out.

            - `type: "retrying"`

          - `BetaManagedAgentsRetryStatusExhausted object`

            This turn is dead and the session returns to idle. Client may send a new prompt. User messages that the agent has not yet read stay queued for a later turn. If the session has `async_tools` enabled, it can stay `running` with no time limit. The client can send a new prompt before it goes idle, which can end open tool calls. It can also go idle with `requires_action` if a tool call still waits on the client.

            - `type: "exhausted"`

          - `BetaManagedAgentsRetryStatusTerminal object`

            The session encountered a terminal error and will transition to `terminated` state.

            - `type: "terminal"`

      - `BetaManagedAgentsModelOverloadedErrorObject object`

        The model is currently overloaded. Emitted after automatic retries are exhausted.

        - `type: "model_overloaded_error"`

        - `message: string`

          Human-readable error description.

        - `retry_status: BetaManagedAgentsRetryStatusRetrying or BetaManagedAgentsRetryStatusExhausted or BetaManagedAgentsRetryStatusTerminal`

          What the client should do next.

          - `BetaManagedAgentsRetryStatusRetrying object`

            The server is retrying automatically. Client should wait; the same error type may fire again as retrying, then once as exhausted when the retry budget runs out.

          - `BetaManagedAgentsRetryStatusExhausted object`

            This turn is dead and the session returns to idle. Client may send a new prompt. User messages that the agent has not yet read stay queued for a later turn. If the session has `async_tools` enabled, it can stay `running` with no time limit. The client can send a new prompt before it goes idle, which can end open tool calls. It can also go idle with `requires_action` if a tool call still waits on the client.

          - `BetaManagedAgentsRetryStatusTerminal object`

            The session encountered a terminal error and will transition to `terminated` state.

      - `BetaManagedAgentsModelRateLimitedErrorObject object`

        The model request was rate-limited.

        - `type: "model_rate_limited_error"`

        - `message: string`

          Human-readable error description.

        - `retry_status: BetaManagedAgentsRetryStatusRetrying or BetaManagedAgentsRetryStatusExhausted or BetaManagedAgentsRetryStatusTerminal`

          What the client should do next.

          - `BetaManagedAgentsRetryStatusRetrying object`

            The server is retrying automatically. Client should wait; the same error type may fire again as retrying, then once as exhausted when the retry budget runs out.

          - `BetaManagedAgentsRetryStatusExhausted object`

            This turn is dead and the session returns to idle. Client may send a new prompt. User messages that the agent has not yet read stay queued for a later turn. If the session has `async_tools` enabled, it can stay `running` with no time limit. The client can send a new prompt before it goes idle, which can end open tool calls. It can also go idle with `requires_action` if a tool call still waits on the client.

          - `BetaManagedAgentsRetryStatusTerminal object`

            The session encountered a terminal error and will transition to `terminated` state.

      - `BetaManagedAgentsModelRequestFailedErrorObject object`

        A model request failed for a reason other than overload or rate-limiting.

        - `type: "model_request_failed_error"`

        - `message: string`

          Human-readable error description.

        - `retry_status: BetaManagedAgentsRetryStatusRetrying or BetaManagedAgentsRetryStatusExhausted or BetaManagedAgentsRetryStatusTerminal`

          What the client should do next.

          - `BetaManagedAgentsRetryStatusRetrying object`

            The server is retrying automatically. Client should wait; the same error type may fire again as retrying, then once as exhausted when the retry budget runs out.

          - `BetaManagedAgentsRetryStatusExhausted object`

            This turn is dead and the session returns to idle. Client may send a new prompt. User messages that the agent has not yet read stay queued for a later turn. If the session has `async_tools` enabled, it can stay `running` with no time limit. The client can send a new prompt before it goes idle, which can end open tool calls. It can also go idle with `requires_action` if a tool call still waits on the client.

          - `BetaManagedAgentsRetryStatusTerminal object`

            The session encountered a terminal error and will transition to `terminated` state.

      - `BetaManagedAgentsMCPConnectionFailedErrorObject object`

        Failed to connect to an MCP server.

        - `type: "mcp_connection_failed_error"`

        - `mcp_server_name: string`

          Name of the MCP server that failed to connect.

        - `message: string`

          Human-readable error description.

        - `retry_status: BetaManagedAgentsRetryStatusRetrying or BetaManagedAgentsRetryStatusExhausted or BetaManagedAgentsRetryStatusTerminal`

          What the client should do next.

          - `BetaManagedAgentsRetryStatusRetrying object`

            The server is retrying automatically. Client should wait; the same error type may fire again as retrying, then once as exhausted when the retry budget runs out.

          - `BetaManagedAgentsRetryStatusExhausted object`

            This turn is dead and the session returns to idle. Client may send a new prompt. User messages that the agent has not yet read stay queued for a later turn. If the session has `async_tools` enabled, it can stay `running` with no time limit. The client can send a new prompt before it goes idle, which can end open tool calls. It can also go idle with `requires_action` if a tool call still waits on the client.

          - `BetaManagedAgentsRetryStatusTerminal object`

            The session encountered a terminal error and will transition to `terminated` state.

      - `BetaManagedAgentsMCPAuthenticationFailedErrorObject object`

        Authentication to an MCP server failed.

        - `type: "mcp_authentication_failed_error"`

        - `mcp_server_name: string`

          Name of the MCP server that failed authentication.

        - `message: string`

          Human-readable error description.

        - `retry_status: BetaManagedAgentsRetryStatusRetrying or BetaManagedAgentsRetryStatusExhausted or BetaManagedAgentsRetryStatusTerminal`

          What the client should do next.

          - `BetaManagedAgentsRetryStatusRetrying object`

            The server is retrying automatically. Client should wait; the same error type may fire again as retrying, then once as exhausted when the retry budget runs out.

          - `BetaManagedAgentsRetryStatusExhausted object`

            This turn is dead and the session returns to idle. Client may send a new prompt. User messages that the agent has not yet read stay queued for a later turn. If the session has `async_tools` enabled, it can stay `running` with no time limit. The client can send a new prompt before it goes idle, which can end open tool calls. It can also go idle with `requires_action` if a tool call still waits on the client.

          - `BetaManagedAgentsRetryStatusTerminal object`

            The session encountered a terminal error and will transition to `terminated` state.

      - `BetaManagedAgentsToolUseLimitReachedErrorObject object`

        The turn stopped at one of two limits on tool use, not because a request failed. One limit is on tool-use rounds (one model response that calls tools, plus running those tools, is one round). The other is on model responses in a row that each request a single tool call and are cut off by the model's output or context limit before the call is complete. None of those calls runs. `message` states the limit that applied. The thread goes idle with `stop_reason: retries_exhausted` (a child thread then terminates); the next `user.message` starts a new turn. If the session has `async_tools` enabled, the thread can stay `running` first. It can also go idle with `requires_action`, without terminating, if a tool call still waits on the client.

        - `type: "tool_use_limit_reached_error"`

        - `message: string`

          Human-readable error description.

        - `retry_status: BetaManagedAgentsRetryStatusRetrying or BetaManagedAgentsRetryStatusExhausted or BetaManagedAgentsRetryStatusTerminal`

          What the client should do next.

          - `BetaManagedAgentsRetryStatusRetrying object`

            The server is retrying automatically. Client should wait; the same error type may fire again as retrying, then once as exhausted when the retry budget runs out.

          - `BetaManagedAgentsRetryStatusExhausted object`

            This turn is dead and the session returns to idle. Client may send a new prompt. User messages that the agent has not yet read stay queued for a later turn. If the session has `async_tools` enabled, it can stay `running` with no time limit. The client can send a new prompt before it goes idle, which can end open tool calls. It can also go idle with `requires_action` if a tool call still waits on the client.

          - `BetaManagedAgentsRetryStatusTerminal object`

            The session encountered a terminal error and will transition to `terminated` state.

      - `BetaManagedAgentsCompactionLimitReachedErrorObject object`

        The turn stopped because the context was compacted the maximum number of times in a row without the model producing a message or a tool call, not because a request failed. The thread goes idle with `stop_reason: retries_exhausted` (a child thread then terminates); the next `user.message` starts a new turn. If the session has `async_tools` enabled, the thread can stay `running` first. It can also go idle with `requires_action`, without terminating, if a tool call still waits on the client.

        - `type: "compaction_limit_reached_error"`

        - `message: string`

          Human-readable error description.

        - `retry_status: BetaManagedAgentsRetryStatusRetrying or BetaManagedAgentsRetryStatusExhausted or BetaManagedAgentsRetryStatusTerminal`

          What the client should do next.

          - `BetaManagedAgentsRetryStatusRetrying object`

            The server is retrying automatically. Client should wait; the same error type may fire again as retrying, then once as exhausted when the retry budget runs out.

          - `BetaManagedAgentsRetryStatusExhausted object`

            This turn is dead and the session returns to idle. Client may send a new prompt. User messages that the agent has not yet read stay queued for a later turn. If the session has `async_tools` enabled, it can stay `running` with no time limit. The client can send a new prompt before it goes idle, which can end open tool calls. It can also go idle with `requires_action` if a tool call still waits on the client.

          - `BetaManagedAgentsRetryStatusTerminal object`

            The session encountered a terminal error and will transition to `terminated` state.

      - `BetaManagedAgentsS3AccessDeniedErrorObject object`

        S3 refused the sandbox's execution role, or the bucket does not belong to the account that created the session. No tool runs in the sandbox until it starts successfully.

        - `type: "s3_access_denied_error"`

        - `message: string`

          Human-readable error description.

        - `path: string or null`

          The `mount_path` of the entry that failed. Null when it could not be identified.

        - `retry_status: BetaManagedAgentsRetryStatusRetrying or BetaManagedAgentsRetryStatusExhausted or BetaManagedAgentsRetryStatusTerminal`

          What the client should do next. Always `exhausted`. Fix the cause before trying again. This error can end a running turn with the stop reason `retries_exhausted`. To retry, send a new message, which tries the mounts and copies again. Messages the session already accepted are kept, so do not send them again. If the session is already idle, it keeps its stop reason, and no `session.status_idle` event follows.

          - `BetaManagedAgentsRetryStatusRetrying object`

            The server is retrying automatically. Client should wait; the same error type may fire again as retrying, then once as exhausted when the retry budget runs out.

          - `BetaManagedAgentsRetryStatusExhausted object`

            This turn is dead and the session returns to idle. Client may send a new prompt. User messages that the agent has not yet read stay queued for a later turn. If the session has `async_tools` enabled, it can stay `running` with no time limit. The client can send a new prompt before it goes idle, which can end open tool calls. It can also go idle with `requires_action` if a tool call still waits on the client.

          - `BetaManagedAgentsRetryStatusTerminal object`

            The session encountered a terminal error and will transition to `terminated` state.

      - `BetaManagedAgentsS3NotFoundErrorObject object`

        The bucket of a mount, or the object of a copy, does not exist. No tool runs in the sandbox until it starts successfully.

        - `type: "s3_not_found_error"`

        - `message: string`

          Human-readable error description.

        - `path: string or null`

          The `mount_path` of the entry that failed. Null when it could not be identified.

        - `retry_status: BetaManagedAgentsRetryStatusRetrying or BetaManagedAgentsRetryStatusExhausted or BetaManagedAgentsRetryStatusTerminal`

          What the client should do next. Always `exhausted`. Fix the cause before trying again. This error can end a running turn with the stop reason `retries_exhausted`. To retry, send a new message, which tries the mounts and copies again. Messages the session already accepted are kept, so do not send them again. If the session is already idle, it keeps its stop reason, and no `session.status_idle` event follows.

          - `BetaManagedAgentsRetryStatusRetrying object`

            The server is retrying automatically. Client should wait; the same error type may fire again as retrying, then once as exhausted when the retry budget runs out.

          - `BetaManagedAgentsRetryStatusExhausted object`

            This turn is dead and the session returns to idle. Client may send a new prompt. User messages that the agent has not yet read stay queued for a later turn. If the session has `async_tools` enabled, it can stay `running` with no time limit. The client can send a new prompt before it goes idle, which can end open tool calls. It can also go idle with `requires_action` if a tool call still waits on the client.

          - `BetaManagedAgentsRetryStatusTerminal object`

            The session encountered a terminal error and will transition to `terminated` state.

      - `BetaManagedAgentsS3MountErrorObject object`

        A mount failed, and no more specific error type describes the cause. It can also be sent, with a null `path`, when the sandbox is not ready in time. No tool runs in the sandbox until it starts successfully.

        - `type: "s3_mount_error"`

        - `message: string`

          Human-readable error description.

        - `path: string or null`

          The `mount_path` of the entry that failed. Null when it could not be identified.

        - `retry_status: BetaManagedAgentsRetryStatusRetrying or BetaManagedAgentsRetryStatusExhausted or BetaManagedAgentsRetryStatusTerminal`

          What the client should do next. Always `exhausted`. Fix the cause, if there is one, before trying again. This error can end a running turn with the stop reason `retries_exhausted`. To retry, send a new message, which tries the mounts and copies again. Messages the session already accepted are kept, so do not send them again. If the session is already idle, it keeps its stop reason, and no `session.status_idle` event follows. If the sandbox stopped while a tool call was running and the retry fails too, create a new session.

          - `BetaManagedAgentsRetryStatusRetrying object`

            The server is retrying automatically. Client should wait; the same error type may fire again as retrying, then once as exhausted when the retry budget runs out.

          - `BetaManagedAgentsRetryStatusExhausted object`

            This turn is dead and the session returns to idle. Client may send a new prompt. User messages that the agent has not yet read stay queued for a later turn. If the session has `async_tools` enabled, it can stay `running` with no time limit. The client can send a new prompt before it goes idle, which can end open tool calls. It can also go idle with `requires_action` if a tool call still waits on the client.

          - `BetaManagedAgentsRetryStatusTerminal object`

            The session encountered a terminal error and will transition to `terminated` state.

      - `BetaManagedAgentsS3CopyErrorObject object`

        A copy failed, and no more specific error type describes the cause. An object over the `s3_object` size limits is one such cause. No tool runs in the sandbox until it starts successfully.

        - `type: "s3_copy_error"`

        - `message: string`

          Human-readable error description.

        - `path: string or null`

          The `mount_path` of the entry that failed. Null when it could not be identified.

        - `retry_status: BetaManagedAgentsRetryStatusRetrying or BetaManagedAgentsRetryStatusExhausted or BetaManagedAgentsRetryStatusTerminal`

          What the client should do next. Always `exhausted`. Fix the cause before trying again. This error can end a running turn with the stop reason `retries_exhausted`. To retry, send a new message, which tries the mounts and copies again. Messages the session already accepted are kept, so do not send them again. If the session is already idle, it keeps its stop reason, and no `session.status_idle` event follows.

          - `BetaManagedAgentsRetryStatusRetrying object`

            The server is retrying automatically. Client should wait; the same error type may fire again as retrying, then once as exhausted when the retry budget runs out.

          - `BetaManagedAgentsRetryStatusExhausted object`

            This turn is dead and the session returns to idle. Client may send a new prompt. User messages that the agent has not yet read stay queued for a later turn. If the session has `async_tools` enabled, it can stay `running` with no time limit. The client can send a new prompt before it goes idle, which can end open tool calls. It can also go idle with `requires_action` if a tool call still waits on the client.

          - `BetaManagedAgentsRetryStatusTerminal object`

            The session encountered a terminal error and will transition to `terminated` state.

      - `BetaManagedAgentsMountPathConflictErrorObject object`

        The `mount_path` of an `s3_mount` or `s3_object` is at, above, or under a mount the sandbox already holds. An `s3_object` under storage kept for this session alone, such as AgentCore session storage, is not a conflict. A retry cannot clear the conflict: create a new session with another path, or change the sandbox.

        - `type: "mount_path_conflict_error"`

        - `message: string`

          Human-readable error description.

        - `path: string or null`

          The `mount_path` of the entry that failed. Null when it could not be identified.

        - `retry_status: BetaManagedAgentsRetryStatusRetrying or BetaManagedAgentsRetryStatusExhausted or BetaManagedAgentsRetryStatusTerminal`

          What the client should do next. Always `exhausted`. Create a new session with another path, or change the sandbox. This error can end a running turn with the stop reason `retries_exhausted`. If the session is already idle, it keeps its stop reason, and no `session.status_idle` event follows.

          - `BetaManagedAgentsRetryStatusRetrying object`

            The server is retrying automatically. Client should wait; the same error type may fire again as retrying, then once as exhausted when the retry budget runs out.

          - `BetaManagedAgentsRetryStatusExhausted object`

            This turn is dead and the session returns to idle. Client may send a new prompt. User messages that the agent has not yet read stay queued for a later turn. If the session has `async_tools` enabled, it can stay `running` with no time limit. The client can send a new prompt before it goes idle, which can end open tool calls. It can also go idle with `requires_action` if a tool call still waits on the client.

          - `BetaManagedAgentsRetryStatusTerminal object`

            The session encountered a terminal error and will transition to `terminated` state.

      - `BetaManagedAgentsWorkingDirectoryErrorObject object`

        `working_directory` does not exist, and the user the session's tools run as may not create it. A retry cannot clear it: create a new session with another path, or change the sandbox.

        - `type: "working_directory_error"`

        - `message: string`

          Human-readable error description.

        - `path: string or null`

          The session's `working_directory`. Null when it could not be identified.

        - `retry_status: BetaManagedAgentsRetryStatusRetrying or BetaManagedAgentsRetryStatusExhausted or BetaManagedAgentsRetryStatusTerminal`

          What the client should do next. Always `exhausted`. Create a new session with another path, or change the sandbox. This error can end a running turn with the stop reason `retries_exhausted`. If the session is already idle, it keeps its stop reason, and no `session.status_idle` event follows.

          - `BetaManagedAgentsRetryStatusRetrying object`

            The server is retrying automatically. Client should wait; the same error type may fire again as retrying, then once as exhausted when the retry budget runs out.

          - `BetaManagedAgentsRetryStatusExhausted object`

            This turn is dead and the session returns to idle. Client may send a new prompt. User messages that the agent has not yet read stay queued for a later turn. If the session has `async_tools` enabled, it can stay `running` with no time limit. The client can send a new prompt before it goes idle, which can end open tool calls. It can also go idle with `requires_action` if a tool call still waits on the client.

          - `BetaManagedAgentsRetryStatusTerminal object`

            The session encountered a terminal error and will transition to `terminated` state.

    - `processed_at: string`

      Timestamp when the error occurred.

      format: date-time

  - `BetaManagedAgentsSessionStatusRescheduledEvent object`

    Indicates the session is recovering from an error state and is rescheduled for execution.

    - `type: "session.status_rescheduled"`

    - `id: string`

      Unique identifier for this event.

    - `processed_at: string`

      Timestamp of status change.

      format: date-time

  - `BetaManagedAgentsSessionStatusRunningEvent object`

    Indicates the session is actively running and the agent is working.

    - `type: "session.status_running"`

    - `id: string`

      Unique identifier for this event.

    - `processed_at: string`

      Timestamp of status change.

      format: date-time

  - `BetaManagedAgentsSessionStatusIdleEvent object`

    Indicates the agent has paused and is awaiting user input.

    - `type: "session.status_idle"`

    - `id: string`

      Unique identifier for this event.

    - `processed_at: string`

      Timestamp of status change.

      format: date-time

    - `stop_details: BetaManagedAgentsSessionRefusalStopDetails or null`

      Structured information about why the session stopped. `null` when there is nothing more to report.

      - `type: "refusal"`

      - `category: "cyber" or "bio" or "frontier_llm" or 3 more or null`

        The policy category that triggered the refusal, or `null` when there is no named category. New values can be added over time.

        - `"cyber"`

        - `"bio"`

        - `"frontier_llm"`

        - `"reasoning_extraction"`

        - `"general_harms"`

        - `"cryptanalysis"`

      - `explanation: string or null`

        Human-readable explanation of the refusal, or `null` when none is available. The wording can change, so do not parse it.

    - `stop_reason: BetaManagedAgentsSessionEndTurn or BetaManagedAgentsSessionRequiresAction or BetaManagedAgentsSessionRetriesExhausted or 2 more`

      - `BetaManagedAgentsSessionEndTurn object`

        The agent completed its turn naturally and is ready for the next user message.

        - `type: "end_turn"`

      - `BetaManagedAgentsSessionRequiresAction object`

        The agent is idle waiting on one or more blocking user-input events (tool confirmation, custom tool result, etc.). Resolving all of them transitions the session back to running. If the session has `async_tools` enabled, it can also go back to running after some of them are resolved, after an accepted `user.message`, or with no input from the client.

        - `type: "requires_action"`

        - `event_ids: array of string`

          The ids of events the agent is blocked on. Resolving fewer than all re-emits `session.status_idle` with the remainder. If the session has `async_tools` enabled, it can go to `running` first, and the next idle event can list other ids. Several idle events can list the same id, so execute each call only once.

      - `BetaManagedAgentsSessionRetriesExhausted object`

        The turn ended because repeated errors exhausted the retry budget or an error escalated to `retry_status: 'exhausted'`.

        - `type: "retries_exhausted"`

      - `BetaManagedAgentsSessionBudgetReached object`

        The agent stopped because the session's tracked list cost reached its budget, or because its usage includes a model with no list price (which the budget cannot measure). Raise the budget to continue — or, if raising is rejected because a model has no list price, remove the budget.

        - `type: "budget_reached"`

      - `BetaManagedAgentsSessionRefusal object`

        The turn ended because the model's response was refused, for example by a safety classifier.

        - `type: "refusal"`

  - `BetaManagedAgentsSessionStatusTerminatedEvent object`

    Indicates the session has terminated, either due to an error or completion.

    - `type: "session.status_terminated"`

    - `id: string`

      Unique identifier for this event.

    - `processed_at: string`

      Timestamp of status change.

      format: date-time

  - `BetaManagedAgentsSessionThreadCreatedEvent object`

    Emitted when a child thread is created. Written to the parent thread's output stream so clients observing the session see child creation.

    - `type: "session.thread_created"`

    - `id: string`

      Unique identifier for this event.

    - `agent_name: string`

      Name of the callable agent the thread runs.

    - `processed_at: string`

      Timestamp when the thread was created.

      format: date-time

    - `session_thread_id: string`

      Public `sthr_` ID of the newly created thread.

    - `workflow_run_id: string or null`

      Identifier of the workflow run that created the thread, or `null` for any other thread.

  - `BetaManagedAgentsSessionThreadStatusRunningEvent object`

    A session thread has begun executing. Emitted on the thread's own stream and cross-posted to the primary stream for child threads.

    - `type: "session.thread_status_running"`

    - `id: string`

      Unique identifier for this event.

    - `agent_name: string`

      Name of the agent the thread runs.

    - `processed_at: string`

      Timestamp of the status transition.

      format: date-time

    - `session_thread_id: string`

      Public sthr_ ID of the thread that started running.

  - `BetaManagedAgentsSessionThreadStatusIdleEvent object`

    A session thread has yielded and is awaiting input. Emitted on the thread's own stream and cross-posted to the primary stream for child threads.

    - `type: "session.thread_status_idle"`

    - `id: string`

      Unique identifier for this event.

    - `agent_name: string`

      Name of the agent the thread runs.

    - `processed_at: string`

      Timestamp of the status transition.

      format: date-time

    - `session_thread_id: string`

      Public sthr_ ID of the thread that went idle.

    - `stop_details: BetaManagedAgentsSessionRefusalStopDetails or null`

      Structured information about why the thread stopped. `null` when there is nothing more to report.

    - `stop_reason: BetaManagedAgentsSessionEndTurn or BetaManagedAgentsSessionRequiresAction or BetaManagedAgentsSessionRetriesExhausted or 2 more`

      - `BetaManagedAgentsSessionEndTurn object`

        The agent completed its turn naturally and is ready for the next user message.

      - `BetaManagedAgentsSessionRequiresAction object`

        The agent is idle waiting on one or more blocking user-input events (tool confirmation, custom tool result, etc.). Resolving all of them transitions the session back to running. If the session has `async_tools` enabled, it can also go back to running after some of them are resolved, after an accepted `user.message`, or with no input from the client.

      - `BetaManagedAgentsSessionRetriesExhausted object`

        The turn ended because repeated errors exhausted the retry budget or an error escalated to `retry_status: 'exhausted'`.

      - `BetaManagedAgentsSessionBudgetReached object`

        The agent stopped because the session's tracked list cost reached its budget, or because its usage includes a model with no list price (which the budget cannot measure). Raise the budget to continue — or, if raising is rejected because a model has no list price, remove the budget.

      - `BetaManagedAgentsSessionRefusal object`

        The turn ended because the model's response was refused, for example by a safety classifier.

  - `BetaManagedAgentsSessionThreadStatusTerminatedEvent object`

    A session thread has terminated and will accept no further input. Emitted on the thread's own stream and cross-posted to the primary stream for child threads.

    - `type: "session.thread_status_terminated"`

    - `id: string`

      Unique identifier for this event.

    - `agent_name: string`

      Name of the agent the thread runs.

    - `processed_at: string`

      Timestamp of the status transition.

      format: date-time

    - `session_thread_id: string`

      Public sthr_ ID of the thread that terminated.

  - `BetaManagedAgentsSessionThreadStatusRescheduledEvent object`

    A session thread hit a transient error and is retrying automatically. Emitted on the thread's own stream and cross-posted to the primary stream for child threads.

    - `type: "session.thread_status_rescheduled"`

    - `id: string`

      Unique identifier for this event.

    - `agent_name: string`

      Name of the agent the thread runs.

    - `processed_at: string`

      Timestamp of the status transition.

      format: date-time

    - `session_thread_id: string`

      Public sthr_ ID of the thread that is retrying.

  - `BetaManagedAgentsBedrockSessionUpdatedEvent object`

    Emitted when a session update changed at least one field. The new configuration applies from the next turn.

    - `type: "session.updated"`

    - `id: string`

      Unique identifier for this event.

      pattern: ^sevt_(local_)?01[1-9A-HJ-NP-Za-km-z]{22}$

    - `processed_at: string`

      Timestamp when the update was applied.

      format: date-time

    - `sent_by: BetaManagedAgentsCallerIdentity or null`

      The caller that made the update. Null when none was recorded.

    - `agent: optional BetaManagedAgentsBedrockSessionAgent`

      The session's effective agent configuration after the update. Present only when the update changed `agent` (tools or mcp_servers); when present it is the full materialised snapshot, not a diff.

      - `type: "agent"`

      - `id: string`

        Unique identifier of the agent.

      - `description: string or null`

        Description of what the agent does. Null if unset.

      - `mcp_servers: array of BetaManagedAgentsGatewayMCPServer`

        MCP servers the agent connects to.

        - `BetaManagedAgentsAWSAgentCoreGatewayMCPServer object`

          MCP server connection through an Amazon Bedrock AgentCore gateway as returned in API responses.

          - `type: "aws_agentcore_gateway"`

          - `gateway_arn: string`

            ARN of the gateway.

          - `name: string`

            Unique name of this server, referenced by mcp_toolset configurations.

      - `model: BetaManagedAgentsModelConfig`

        Model the agent uses.

        - `id: BetaManagedAgentsModel`

          The model that will power your agent.

          See [models](https://docs.anthropic.com/en/docs/models-overview) for additional details and options.

          - `"claude-opus-5-6"`

            Powerful intelligence for coding, knowledge work, and long-running agents

          - `"claude-sonnet-5-6"`

            Efficient model for coding and agents

          - `"claude-fable-5-2"`

            Built for the most ambitious work in coding, enterprise workflows, and the sciences

          - `"claude-haiku-5-5"`

            Fastest model for high-volume, real-time tasks

          - `"claude-sonnet-5-5"`

            Efficient model for coding and agents

          - `"claude-opus-5-5"`

            Powerful intelligence for coding, knowledge work, and long-running agents

          - `"claude-fable-5-1"`

            Frontier intelligence for ambitious tasks across coding, scientific discovery, and enterprise workflows

          - `"claude-sonnet-5"`

            Efficient model for coding and agents

          - `"claude-fable-5"`

            Next generation of intelligence for the hardest knowledge work and coding problems

          - `"claude-opus-5"`

            Powerful intelligence for long-running agents and coding

          - `"claude-opus-4-8"`

            Powerful intelligence for long-running agents and coding

          - `"claude-opus-4-7"`

            Powerful intelligence for long-running agents and coding

          - `"claude-opus-4-6"`

            Powerful intelligence for long-running agents and coding

          - `"claude-sonnet-4-6"`

            Best combination of speed and intelligence

          - `"claude-haiku-4-5"`

          - `"claude-haiku-4-5-20251001"`

          - `"claude-opus-4-5"`

            **Deprecated**: Will reach end-of-life on January 22, 2027. Please migrate to claude-opus-5-5. Visit https://docs.anthropic.com/en/docs/resources/model-deprecations for more information.

            Powerful intelligence for long-running agents and coding

          - `"claude-opus-4-5-20251101"`

            **Deprecated**: Will reach end-of-life on January 22, 2027. Please migrate to claude-opus-5-5. Visit https://docs.anthropic.com/en/docs/resources/model-deprecations for more information.

            Powerful intelligence for long-running agents and coding

          - `string`

        - `effort: optional BetaManagedAgentsEffortLow or BetaManagedAgentsEffortMedium or BetaManagedAgentsEffortHigh or 2 more`

          How hard Claude works on each inference call. One of `low`, `medium`, `high`, `xhigh`, `max`. Always present; resolved to the per-model default at save time when not supplied.

          - `BetaManagedAgentsEffortLow object`

            Low effort. Favors latency over reasoning depth.

            - `type: "low"`

          - `BetaManagedAgentsEffortMedium object`

            Medium effort. Balances latency and reasoning depth.

            - `type: "medium"`

          - `BetaManagedAgentsEffortHigh object`

            High effort. Favors reasoning depth.

            - `type: "high"`

          - `BetaManagedAgentsEffortXHigh object`

            Extra-high effort. Not all models accept this level.

            - `type: "xhigh"`

          - `BetaManagedAgentsEffortMax object`

            Maximum effort. Favors reasoning depth over latency.

            - `type: "max"`

        - `inference_geo: optional string`

          Geographic region for model inference. When unset, requests fall through to the workspace's default_inference_geo.

        - `speed: optional "standard" or "fast"`

          Inference speed mode. `fast` provides significantly faster output token generation at premium pricing. Defaults to `standard`. Not all models support `fast`; invalid combinations are rejected at create time.

          - `"standard"`

          - `"fast"`

      - `multiagent: BetaManagedAgentsBedrockSessionMultiagent or null`

        Resolved multiagent orchestration configuration. Null when the agent is single-threaded.

        - `BetaManagedAgentsBedrockSessionMultiagentCoordinator object`

          Resolved coordinator topology with full agent definitions for each roster member.

          - `type: "coordinator"`

          - `agents: array of BetaManagedAgentsBedrockSessionRosterEntry`

            Full `agent` definitions the coordinator may spawn as session threads.

            - `BetaManagedAgentsBedrockSessionThreadAgent object`

              Resolved `agent` definition for a single `session_thread` on Amazon Bedrock. Snapshot of the agent at thread creation time. The multiagent roster is not repeated here; read it from the session's `agent`.

              - `type: "agent"`

              - `id: string`

                Unique identifier of the agent.

              - `description: string or null`

                Description of what the agent does. Null if unset.

              - `mcp_servers: array of BetaManagedAgentsGatewayMCPServer`

                MCP servers the agent connects to.

                - `BetaManagedAgentsAWSAgentCoreGatewayMCPServer object`

                  MCP server connection through an Amazon Bedrock AgentCore gateway as returned in API responses.

              - `model: BetaManagedAgentsModelConfig`

                Model the agent uses.

              - `name: string`

                Human-readable name of the agent.

              - `skills: array of BetaManagedAgentsSandboxSkill`

                Folders of skills available to the agent, with `{session_id}` filled in.

                - `BetaManagedAgentsSandboxPathSkill object`

                  A folder in the session's sandbox that contains skills, as returned in API responses.

                  - `type: "sandbox_path"`

                  - `path: string`

                    Absolute path of the folder.

                - `BetaManagedAgentsS3MountSkill object`

                  An S3 folder that contains skills, as returned in API responses.

                  - `type: "s3_mount"`

                  - `mount_path: string`

                    Where the folder is mounted in the sandbox.

                  - `region: string`

                    AWS Region of the bucket.

                  - `s3_uri: string`

                    The S3 folder, with exactly one trailing `/`. `{session_id}` is returned as written.

              - `system: string or null`

                System prompt. Null if unset.

              - `tools: array of BetaManagedAgentsBedrockAgentTool`

                Tool configurations available to the agent.

                - `BetaManagedAgentsAgentToolset20260401 object`

                  - `type: "agent_toolset_20260401"`

                  - `configs: array of BetaManagedAgentsAgentToolConfig`

                    - `BetaManagedAgentsBashToolConfig object`

                      Configuration for the bash tool.

                      - `type: "bash"`

                      - `enabled: boolean`

                      - `name: "bash"`

                      - `permission_policy: BetaManagedAgentsAlwaysAllowPolicy or BetaManagedAgentsAlwaysAskPolicy or BetaManagedAgentsAutoPolicy`

                        Permission policy for tool execution.

                        - `BetaManagedAgentsAlwaysAllowPolicy object`

                          Tool calls are automatically approved without user confirmation.

                          - `type: "always_allow"`

                        - `BetaManagedAgentsAlwaysAskPolicy object`

                          Tool calls require user confirmation before execution.

                          - `type: "always_ask"`

                        - `BetaManagedAgentsAutoPolicy object`

                          The server decides each tool call individually: it judges, from the tool, its input, and the session content so far, whether the call is safe to execute or high-risk, and evaluates it to allow when judged safe and to deny when judged high-risk. A call the server cannot reach a judgement on evaluates to ask, or for some causes to deny, for example when the organization is out of credits or has reached a spend limit.

                          - `type: "auto"`

                    - `BetaManagedAgentsEditToolConfig object`

                      Configuration for the edit tool.

                      - `type: "edit"`

                      - `enabled: boolean`

                      - `name: "edit"`

                      - `permission_policy: BetaManagedAgentsAlwaysAllowPolicy or BetaManagedAgentsAlwaysAskPolicy or BetaManagedAgentsAutoPolicy`

                        Permission policy for tool execution.

                        - `BetaManagedAgentsAlwaysAllowPolicy object`

                          Tool calls are automatically approved without user confirmation.

                        - `BetaManagedAgentsAlwaysAskPolicy object`

                          Tool calls require user confirmation before execution.

                        - `BetaManagedAgentsAutoPolicy object`

                          The server decides each tool call individually: it judges, from the tool, its input, and the session content so far, whether the call is safe to execute or high-risk, and evaluates it to allow when judged safe and to deny when judged high-risk. A call the server cannot reach a judgement on evaluates to ask, or for some causes to deny, for example when the organization is out of credits or has reached a spend limit.

                    - `BetaManagedAgentsReadToolConfig object`

                      Configuration for the read tool.

                      - `type: "read"`

                      - `enabled: boolean`

                      - `name: "read"`

                      - `permission_policy: BetaManagedAgentsAlwaysAllowPolicy or BetaManagedAgentsAlwaysAskPolicy or BetaManagedAgentsAutoPolicy`

                        Permission policy for tool execution.

                        - `BetaManagedAgentsAlwaysAllowPolicy object`

                          Tool calls are automatically approved without user confirmation.

                        - `BetaManagedAgentsAlwaysAskPolicy object`

                          Tool calls require user confirmation before execution.

                        - `BetaManagedAgentsAutoPolicy object`

                          The server decides each tool call individually: it judges, from the tool, its input, and the session content so far, whether the call is safe to execute or high-risk, and evaluates it to allow when judged safe and to deny when judged high-risk. A call the server cannot reach a judgement on evaluates to ask, or for some causes to deny, for example when the organization is out of credits or has reached a spend limit.

                    - `BetaManagedAgentsWriteToolConfig object`

                      Configuration for the write tool.

                      - `type: "write"`

                      - `enabled: boolean`

                      - `name: "write"`

                      - `permission_policy: BetaManagedAgentsAlwaysAllowPolicy or BetaManagedAgentsAlwaysAskPolicy or BetaManagedAgentsAutoPolicy`

                        Permission policy for tool execution.

                        - `BetaManagedAgentsAlwaysAllowPolicy object`

                          Tool calls are automatically approved without user confirmation.

                        - `BetaManagedAgentsAlwaysAskPolicy object`

                          Tool calls require user confirmation before execution.

                        - `BetaManagedAgentsAutoPolicy object`

                          The server decides each tool call individually: it judges, from the tool, its input, and the session content so far, whether the call is safe to execute or high-risk, and evaluates it to allow when judged safe and to deny when judged high-risk. A call the server cannot reach a judgement on evaluates to ask, or for some causes to deny, for example when the organization is out of credits or has reached a spend limit.

                    - `BetaManagedAgentsGlobToolConfig object`

                      Configuration for the glob tool.

                      - `type: "glob"`

                      - `enabled: boolean`

                      - `name: "glob"`

                      - `permission_policy: BetaManagedAgentsAlwaysAllowPolicy or BetaManagedAgentsAlwaysAskPolicy or BetaManagedAgentsAutoPolicy`

                        Permission policy for tool execution.

                        - `BetaManagedAgentsAlwaysAllowPolicy object`

                          Tool calls are automatically approved without user confirmation.

                        - `BetaManagedAgentsAlwaysAskPolicy object`

                          Tool calls require user confirmation before execution.

                        - `BetaManagedAgentsAutoPolicy object`

                          The server decides each tool call individually: it judges, from the tool, its input, and the session content so far, whether the call is safe to execute or high-risk, and evaluates it to allow when judged safe and to deny when judged high-risk. A call the server cannot reach a judgement on evaluates to ask, or for some causes to deny, for example when the organization is out of credits or has reached a spend limit.

                    - `BetaManagedAgentsGrepToolConfig object`

                      Configuration for the grep tool.

                      - `type: "grep"`

                      - `enabled: boolean`

                      - `name: "grep"`

                      - `permission_policy: BetaManagedAgentsAlwaysAllowPolicy or BetaManagedAgentsAlwaysAskPolicy or BetaManagedAgentsAutoPolicy`

                        Permission policy for tool execution.

                        - `BetaManagedAgentsAlwaysAllowPolicy object`

                          Tool calls are automatically approved without user confirmation.

                        - `BetaManagedAgentsAlwaysAskPolicy object`

                          Tool calls require user confirmation before execution.

                        - `BetaManagedAgentsAutoPolicy object`

                          The server decides each tool call individually: it judges, from the tool, its input, and the session content so far, whether the call is safe to execute or high-risk, and evaluates it to allow when judged safe and to deny when judged high-risk. A call the server cannot reach a judgement on evaluates to ask, or for some causes to deny, for example when the organization is out of credits or has reached a spend limit.

                    - `BetaManagedAgentsWebFetchToolConfig object`

                      Configuration for the web_fetch tool.

                      - `type: "web_fetch"`

                      - `enabled: boolean`

                      - `name: "web_fetch"`

                      - `permission_policy: BetaManagedAgentsAlwaysAllowPolicy or BetaManagedAgentsAlwaysAskPolicy or BetaManagedAgentsAutoPolicy`

                        Permission policy for tool execution.

                        - `BetaManagedAgentsAlwaysAllowPolicy object`

                          Tool calls are automatically approved without user confirmation.

                        - `BetaManagedAgentsAlwaysAskPolicy object`

                          Tool calls require user confirmation before execution.

                        - `BetaManagedAgentsAutoPolicy object`

                          The server decides each tool call individually: it judges, from the tool, its input, and the session content so far, whether the call is safe to execute or high-risk, and evaluates it to allow when judged safe and to deny when judged high-risk. A call the server cannot reach a judgement on evaluates to ask, or for some causes to deny, for example when the organization is out of credits or has reached a spend limit.

                      - `url_sources: BetaManagedAgentsWebFetchURLSources or null`

                        Which sources contribute URLs the tool may fetch, always in the object form. Null when not set, which allows every source.

                        - `client_tool_results: BetaManagedAgentsWebFetchURLSourceToolFilter or null`

                          Which custom tools' results contribute URLs that may be fetched. Null when not set, which allows every custom tool's results.

                          - `BetaManagedAgentsWebFetchURLSourceAll object`

                            Every URL from this source may be fetched. This is the default.

                            - `type: "all"`

                          - `BetaManagedAgentsWebFetchURLSourceNone object`

                            This source contributes no URLs that may be fetched.

                            - `type: "none"`

                          - `BetaManagedAgentsWebFetchURLSourceOnly object`

                            Only the named tools' results contribute URLs that may be fetched.

                            - `type: "only"`

                            - `tools: array of BetaManagedAgentsWebFetchURLSourceToolReference`

                              The tools whose results contribute. Between 1 and 128 entries, each with a different name. An empty list is rejected; use "none" to allow no tool's results.

                              - `type: "tool_reference"`

                                Must be "tool_reference".

                              - `name: string`

                                Name of the tool. Compared exactly, so upper and lower case letters are different.

                                minLength: 1, maxLength: 128

                          - `BetaManagedAgentsWebFetchURLSourceExcept object`

                            Every tool's results contribute URLs that may be fetched, except the named tools' results.

                            - `type: "except"`

                            - `tools: array of BetaManagedAgentsWebFetchURLSourceToolReference`

                              The tools whose results do not contribute. Between 1 and 128 entries, each with a different name. An empty list is rejected; use "all" to leave out no tool's results.

                              - `type: "tool_reference"`

                                Must be "tool_reference".

                              - `name: string`

                                Name of the tool. Compared exactly, so upper and lower case letters are different.

                                minLength: 1, maxLength: 128

                        - `server_tool_results: BetaManagedAgentsWebFetchURLSourceToolFilter or null`

                          Which of the web_search and web_fetch tools' results contribute URLs that may be fetched. Null when not set, which allows both.

                        - `user_input: BetaManagedAgentsWebFetchURLSourceUserInput or null`

                          Whether URLs in the text of user messages may be fetched. Null when not set, which allows them.

                          - `BetaManagedAgentsWebFetchURLSourceAll object`

                            Every URL from this source may be fetched. This is the default.

                          - `BetaManagedAgentsWebFetchURLSourceNone object`

                            This source contributes no URLs that may be fetched.

                      - `allowed_domains: optional array of string`

                      - `blocked_domains: optional array of string`

                      - `max_content_tokens: optional number or null`

                        format: int32

                    - `BetaManagedAgentsWebSearchToolConfig object`

                      Configuration for the web_search tool.

                      - `type: "web_search"`

                      - `enabled: boolean`

                      - `name: "web_search"`

                      - `permission_policy: BetaManagedAgentsAlwaysAllowPolicy or BetaManagedAgentsAlwaysAskPolicy or BetaManagedAgentsAutoPolicy`

                        Permission policy for tool execution.

                        - `BetaManagedAgentsAlwaysAllowPolicy object`

                          Tool calls are automatically approved without user confirmation.

                        - `BetaManagedAgentsAlwaysAskPolicy object`

                          Tool calls require user confirmation before execution.

                        - `BetaManagedAgentsAutoPolicy object`

                          The server decides each tool call individually: it judges, from the tool, its input, and the session content so far, whether the call is safe to execute or high-risk, and evaluates it to allow when judged safe and to deny when judged high-risk. A call the server cannot reach a judgement on evaluates to ask, or for some causes to deny, for example when the organization is out of credits or has reached a spend limit.

                      - `allowed_domains: optional array of string`

                      - `blocked_domains: optional array of string`

                      - `user_location: optional BetaManagedAgentsUserLocation or null`

                        Approximate user location for search result localization.

                        - `type: "approximate"`

                          Location precision. Only "approximate" is supported.

                        - `city: optional string or null`

                          City name.

                          minLength: 1, maxLength: 255

                        - `country: optional string or null`

                          Two-letter ISO 3166-1 country code, uppercase.

                          pattern: ^[A-Z]{2}$

                        - `region: optional string or null`

                          Region or state name.

                          minLength: 1, maxLength: 255

                        - `timezone: optional string or null`

                          IANA timezone identifier, e.g. "America/Los_Angeles".

                          minLength: 1, maxLength: 255

                  - `default_config: BetaManagedAgentsAgentToolsetDefaultConfig`

                    Resolved default configuration for agent tools.

                    - `enabled: boolean`

                    - `permission_policy: BetaManagedAgentsAlwaysAllowPolicy or BetaManagedAgentsAlwaysAskPolicy or BetaManagedAgentsAutoPolicy`

                      Permission policy for tool execution.

                      - `BetaManagedAgentsAlwaysAllowPolicy object`

                        Tool calls are automatically approved without user confirmation.

                      - `BetaManagedAgentsAlwaysAskPolicy object`

                        Tool calls require user confirmation before execution.

                      - `BetaManagedAgentsAutoPolicy object`

                        The server decides each tool call individually: it judges, from the tool, its input, and the session content so far, whether the call is safe to execute or high-risk, and evaluates it to allow when judged safe and to deny when judged high-risk. A call the server cannot reach a judgement on evaluates to ask, or for some causes to deny, for example when the organization is out of credits or has reached a spend limit.

                - `BetaManagedAgentsMCPToolset object`

                  - `type: "mcp_toolset"`

                  - `configs: array of BetaManagedAgentsMCPToolConfig`

                    - `enabled: boolean`

                    - `name: string`

                    - `permission_policy: BetaManagedAgentsAlwaysAllowPolicy or BetaManagedAgentsAlwaysAskPolicy or BetaManagedAgentsAutoPolicy`

                      Permission policy for tool execution.

                      - `BetaManagedAgentsAlwaysAllowPolicy object`

                        Tool calls are automatically approved without user confirmation.

                      - `BetaManagedAgentsAlwaysAskPolicy object`

                        Tool calls require user confirmation before execution.

                      - `BetaManagedAgentsAutoPolicy object`

                        The server decides each tool call individually: it judges, from the tool, its input, and the session content so far, whether the call is safe to execute or high-risk, and evaluates it to allow when judged safe and to deny when judged high-risk. A call the server cannot reach a judgement on evaluates to ask, or for some causes to deny, for example when the organization is out of credits or has reached a spend limit.

                  - `default_config: BetaManagedAgentsMCPToolsetDefaultConfig`

                    Resolved default configuration for all tools from an MCP server.

                    - `enabled: boolean`

                    - `permission_policy: BetaManagedAgentsAlwaysAllowPolicy or BetaManagedAgentsAlwaysAskPolicy or BetaManagedAgentsAutoPolicy`

                      Permission policy for tool execution.

                      - `BetaManagedAgentsAlwaysAllowPolicy object`

                        Tool calls are automatically approved without user confirmation.

                      - `BetaManagedAgentsAlwaysAskPolicy object`

                        Tool calls require user confirmation before execution.

                      - `BetaManagedAgentsAutoPolicy object`

                        The server decides each tool call individually: it judges, from the tool, its input, and the session content so far, whether the call is safe to execute or high-risk, and evaluates it to allow when judged safe and to deny when judged high-risk. A call the server cannot reach a judgement on evaluates to ask, or for some causes to deny, for example when the organization is out of credits or has reached a spend limit.

                  - `mcp_server_name: string`

                - `BetaManagedAgentsCustomTool object`

                  A custom tool as returned in API responses.

                  - `type: "custom"`

                  - `description: string`

                  - `input_schema: BetaManagedAgentsCustomToolInputSchema`

                    JSON Schema for custom tool input parameters.

                    - `type: "object"`

                    - `properties: optional map[unknown] or null`

                    - `required: optional array of string or null`

                  - `name: string`

                  - `permission_policy: optional BetaManagedAgentsAlwaysAllowPolicy or BetaManagedAgentsAlwaysAskPolicy or BetaManagedAgentsAutoPolicy`

                    Permission policy for this tool. Can be absent when none was set, which means always_allow.

                    - `BetaManagedAgentsAlwaysAllowPolicy object`

                      Tool calls are automatically approved without user confirmation.

                    - `BetaManagedAgentsAlwaysAskPolicy object`

                      Tool calls require user confirmation before execution.

                    - `BetaManagedAgentsAutoPolicy object`

                      The server decides each tool call individually: it judges, from the tool, its input, and the session content so far, whether the call is safe to execute or high-risk, and evaluates it to allow when judged safe and to deny when judged high-risk. A call the server cannot reach a judgement on evaluates to ask, or for some causes to deny, for example when the organization is out of credits or has reached a spend limit.

                - `BetaManagedAgentsMemoryToolset20261030 object`

                  The memory toolset of an agent, with every default filled in.

                  - `type: "memory_toolset_20261030"`

                  - `configs: array of BetaManagedAgentsMemoryToolConfig`

                    The entries the request sent, in its order. Empty if it sent none.

                    - `type: BetaManagedAgentsMemoryToolName`

                      The same value as `name`.

                      - `"memory_list"`

                      - `"memory_read"`

                      - `"memory_search"`

                      - `"memory_write"`

                      - `"memory_str_replace"`

                      - `"memory_append"`

                      - `"memory_delete"`

                    - `enabled: boolean`

                    - `name: BetaManagedAgentsMemoryToolName`

                      Memory tool identifier. `memory_list`, `memory_read` and `memory_search` read. `memory_write`, `memory_str_replace`, `memory_append` and `memory_delete` write.

                    - `permission_policy: BetaManagedAgentsAlwaysAllowPolicy or BetaManagedAgentsAlwaysAskPolicy or BetaManagedAgentsAutoPolicy`

                      Permission policy for tool execution.

                      - `BetaManagedAgentsAlwaysAllowPolicy object`

                        Tool calls are automatically approved without user confirmation.

                      - `BetaManagedAgentsAlwaysAskPolicy object`

                        Tool calls require user confirmation before execution.

                      - `BetaManagedAgentsAutoPolicy object`

                        The server decides each tool call individually: it judges, from the tool, its input, and the session content so far, whether the call is safe to execute or high-risk, and evaluates it to allow when judged safe and to deny when judged high-risk. A call the server cannot reach a judgement on evaluates to ask, or for some causes to deny, for example when the organization is out of credits or has reached a spend limit.

                  - `default_config: BetaManagedAgentsAgentToolsetDefaultConfig`

                    Resolved default configuration for agent tools.

              - `version: number`

                Version of the agent the snapshot was taken from.

                format: int32

      - `name: string`

        Human-readable name of the agent.

      - `skills: array of BetaManagedAgentsSandboxSkill`

        Folders of skills available to the agent, with `{session_id}` filled in.

        - `BetaManagedAgentsSandboxPathSkill object`

          A folder in the session's sandbox that contains skills, as returned in API responses.

        - `BetaManagedAgentsS3MountSkill object`

          An S3 folder that contains skills, as returned in API responses.

      - `system: string or null`

        System prompt. Null if unset.

      - `tools: array of BetaManagedAgentsBedrockAgentTool`

        Tool configurations available to the agent.

        - `BetaManagedAgentsAgentToolset20260401 object`

        - `BetaManagedAgentsMCPToolset object`

        - `BetaManagedAgentsCustomTool object`

          A custom tool as returned in API responses.

        - `BetaManagedAgentsMemoryToolset20261030 object`

          The memory toolset of an agent, with every default filled in.

      - `version: number`

        Version of the agent the session was created from.

        format: int32

    - `budget: optional BetaManagedAgentsBudgetLimit or null`

      The session's budget after the update: the new budget when set or replaced, or null when the update removed it. Present only when the update changed the budget.

      - `type: "limit"`

      - `max_list_cost: BetaMonetaryAmount`

        Maximum list cost the session may accrue. List price is used regardless of any negotiated discount, so the cap fires at or before the actual charge.

        - `amount: string`

          Amount in minor units of the currency, as an integer decimal string with no leading zeros: "2500" is $25.00 and "50" is fifty cents. A string rather than a number so no float rounding is ever applied.

          maxLength: 19, pattern: ^(0|[1-9]\d*)$

        - `currency: BetaCurrency`

          Uppercase ISO-4217 currency code. `USD` is the only currency currently supported; the accepted set is closed and grows only when a new currency is priced.

    - `metadata: optional map[string]`

      The session's full metadata after the update, when this field has entries. If the field is absent or `{}`, the metadata did not change or was cleared. To get the metadata, read the session.

    - `title: optional string`

      The session's new title. Present only when the update changed it.

  - `BetaManagedAgentsSessionDeletedEvent object`

    Emitted when a session has been deleted. Terminates any active event stream — no further events will be emitted for this session.

    - `type: "session.deleted"`

    - `id: string`

      Unique identifier for this event.

    - `processed_at: string`

      Timestamp when the session was deleted.

      format: date-time

  - `BetaManagedAgentsSessionUsageEvent object`

    Periodic snapshot of the session's cumulative usage and tracked list cost.

    - `type: "session.usage"`

    - `id: string`

      Unique identifier for this event.

    - `processed_at: string`

      Timestamp when the snapshot was taken.

      format: date-time

    - `usage: BetaManagedAgentsSessionUsageSnapshot`

      The session's cumulative usage at the snapshot time.

      - `active_seconds: optional number`

        Cumulative time in seconds during which the session had at least one thread in running status. Overlapping activity from concurrent threads is counted once. This is the duration the session's runtime cost is priced on.

        format: double

      - `cache_creation: optional BetaManagedAgentsCacheCreationUsage`

        Tokens used to create prompt cache entries, broken down by cache TTL.

        - `ephemeral_1h_input_tokens: optional number`

          Tokens used to create 1-hour ephemeral cache entries.

          format: int64

        - `ephemeral_5m_input_tokens: optional number`

          Tokens used to create 5-minute ephemeral cache entries.

          format: int64

      - `cache_read_input_tokens: optional number`

        Total tokens read from prompt cache.

        format: int64

      - `input_tokens: optional number`

        Total input tokens consumed across all turns.

        format: int64

      - `list_cost: optional BetaMonetaryAmount`

        Cumulative list cost of the session across all turns, priced at public list rates.

      - `output_tokens: optional number`

        Total output tokens generated across all turns.

        format: int64

      - `server_tool_use: optional BetaManagedAgentsServerToolUsage`

        Cumulative server-executed tool usage across all turns.

        - `web_fetch_requests: optional number`

          Number of server-executed web fetch requests.

          format: int32

        - `web_search_requests: optional number`

          Number of server-executed web search requests.

          format: int32

    - `budget: optional BetaManagedAgentsBudgetLimit or null`

      The session's configured budget at the snapshot time, or null when the session has no budget.

  - `BetaManagedAgentsBedrockAgentMCPElicitationEvent object`

    An MCP server needs a person to act before it can finish a tool call, for example to sign in or give consent at a link. MCP calls this an elicitation. The person is the one who signed in through an identity provider and created the session: the `person_actor` in the session's `created_by`. The service sends this event only on a session that a person created and whose agent names a gateway that takes the person's token. On any other session, for example one whose `created_by` is a `role_actor`, a tool call whose MCP server asks ends with an error result.

    Show the request to the person, then send a `user.mcp_elicitation_response` event. Until then, or until a `user.interrupt` reaches the thread, the call waits. Such an interrupt ends the tool call with an error result, and the service applies no answer after it. The wait has no default answer and no time limit, but you can answer only while the session accepts events: a terminated or archived session accepts none. If the person needs a new link, send `accept`. A new link comes only if the MCP server asks again.

    Act on this event when it arrives. Do not wait for `session.status_idle`, which comes only when every thread is idle. The `session.thread_status_idle` event of the waiting thread has `stop_reason.type` `requires_action`, and its `stop_reason.event_ids` holds this event's id.

    - `type: "agent.mcp_elicitation"`

    - `id: string`

      Identifier for this event. A child thread's event has two copies, one in each stream, with the same id. A `user.mcp_elicitation_response` names it in `mcp_elicitation_id`.

      pattern: ^sevt_(local_)?01[1-9A-HJ-NP-Za-km-z]{22}$

    - `mcp_server_name: string`

      Name of the MCP server that asks. It is the same name as on the `agent.mcp_tool_use` event of the waiting call, and it names an entry of `mcp_servers` on the agent whose thread made the call.

    - `mcp_tool_use_id: string`

      The id of the `agent.mcp_tool_use` event of the waiting call. That event has the tool's name. If a child thread made the call, that event may be in the child thread's stream and not in the primary thread's stream. On the primary thread's copy of this event, `session_thread_id` names that thread.

      pattern: ^sevt_(local_)?01[1-9A-HJ-NP-Za-km-z]{22}$

    - `processed_at: string`

      Timestamp when this event was processed.

      format: date-time

    - `request: BetaManagedAgentsBedrockMCPElicitationRequest`

      What the MCP server asks the person to do.

      - `BetaManagedAgentsBedrockMCPElicitationURLRequest object`

        A link that the MCP server asks the person to open. The MCP server writes both the link and the message, and the service checks the form of the link and its host, not the page that it leads to. Every AWS account shares that host, so the host does not show who made the link or where it leads. Treat the link and the message as untrusted content from the MCP server. Show the person the whole link and which MCP server asks (`mcp_server_name` on the `agent.mcp_elicitation` event). Do not fetch or open the link until the person chooses to. Open it in a browser view that neither your application nor a model can read.

        - `type: "url"`

        - `message: string`

          Plain text from the MCP server, at most 10,000 characters. Empty when the MCP server gave none. The service takes the link out of this text: a word that holds the link's host reads `[link removed]`, and the whole text reads `[link removed]` when another word holds a part of the link that can be secret. Show it as plain text. Do not turn any address in it into a clickable link.

        - `url: string or null`

          The link, an `https` address of at most 8,192 bytes on the host `bedrock-agentcore.{region}.amazonaws.com`, where `{region}` is the AWS Region in the gateway's `gateway_arn`, with no port, user name or password. Only the person who created the session can read it. Every other caller gets null: to get the link, your application must read this event while signed in as that person.

    - `session_thread_id: string or null`

      The id of the child thread that made the call. It has a value only on the copy of this event in the primary thread's stream. Null on the child thread's own stream, and when the primary thread made the call. Both copies have the same `id`, so answer once.

      pattern: ^sthr_(local_)?01[1-9A-HJ-NP-Za-km-z]{22}$

  - `BetaManagedAgentsBedrockUserMCPElicitationResponseEvent object`

    An answer to an `agent.mcp_elicitation`, as the service returns it. The event list holds only the answer that the service applied. The response to your send-events request holds this event for every answer, even for an answer that the service did not apply.

    - `type: "user.mcp_elicitation_response"`

    - `id: string`

      Unique identifier for this event.

      pattern: ^sevt_(local_)?01[1-9A-HJ-NP-Za-km-z]{22}$

    - `mcp_elicitation_id: string`

      The id of the `agent.mcp_elicitation` event that this answers.

      pattern: ^sevt_(local_)?01[1-9A-HJ-NP-Za-km-z]{22}$

    - `processed_at: string or null`

      Timestamp when the service applied the answer. Null until then, so it is always null in the response to your send-events request.

      format: date-time

    - `response: BetaManagedAgentsBedrockMCPElicitationResponse`

      The answer. More types can be added: if you read a type that you do not recognize, treat the elicitation as answered.

      - `BetaManagedAgentsBedrockMCPElicitationAccept object`

        Send this in any of three cases: your application has completed the consent (see the parameters of `user.mcp_elicitation_response`), the person has already given the same consent at a different link, or the person needs a new link. The service then makes the tool call again with the same input, and writes no second `agent.mcp_tool_use` event. If the tool is by then removed or disabled, or the `mcp_servers` entry of that name has changed, the service does not make the call, and the tool call ends with an error result. If the first call already changed something, that change can happen twice. `accept` does not show that the consent succeeded: only the MCP server knows that, and it can ask again with a new `agent.mcp_elicitation`.

        - `type: "accept"`

      - `BetaManagedAgentsBedrockMCPElicitationDecline object`

        The person said no. The tool call ends with an error result.

        - `type: "decline"`

      - `BetaManagedAgentsBedrockMCPElicitationCancel object`

        The person left without choosing. The tool call ends with an error result.

        - `type: "cancel"`

    - `sent_by: BetaManagedAgentsCallerIdentity or null`

      The caller that sent this event. Null when no sender was recorded.

    - `session_thread_id: string or null`

      The id of the child thread that waited. Null if the primary thread made the call. It can also be null in the response to your send-events request, for an answer that the service did not apply. This event is in the primary thread's stream.

      pattern: ^sthr_(local_)?01[1-9A-HJ-NP-Za-km-z]{22}$

  - `BetaManagedAgentsSpanModelRequestStartEvent object`

    Emitted when a model request is initiated by the agent.

    - `type: "span.model_request_start"`

    - `id: string`

      Unique identifier for this event.

    - `processed_at: string`

      Timestamp when the model request started.

      format: date-time

  - `BetaManagedAgentsSpanModelRequestEndEvent object`

    Emitted when a model request completes.

    - `type: "span.model_request_end"`

    - `id: string`

      Unique identifier for this event.

    - `is_error: boolean or null`

      Whether the model request resulted in an error.

    - `model_request_start_id: string`

      The id of the corresponding `span.model_request_start` event.

    - `model_usage: BetaManagedAgentsSpanModelUsage`

      Token usage for this model request.

      - `cache_creation_input_tokens: number`

        Tokens used to create prompt cache in this request.

        format: int32

      - `cache_read_input_tokens: number`

        Tokens read from prompt cache in this request.

        format: int32

      - `input_tokens: number`

        Input tokens consumed by this request.

        format: int32

      - `output_tokens: number`

        Output tokens generated by this request.

        format: int32

      - `speed: optional "standard" or "fast" or null`

        Inference speed tier this request actually ran at. Mirrors `usage.speed` on /v1/messages. Only present when the fast-mode beta is active.

        - `"standard"`

        - `"fast"`

    - `processed_at: string`

      Timestamp when the model request completed.

      format: date-time

  - `BetaManagedAgentsSpanOutcomeEvaluationStartEvent object`

    Emitted when an outcome evaluation cycle begins.

    - `type: "span.outcome_evaluation_start"`

    - `id: string`

      Unique identifier for this event.

    - `iteration: number`

      0-indexed revision cycle. 0 is the first evaluation; 1 is the re-evaluation after the first revision; etc.

      format: int32

    - `outcome_id: string`

      The `outc_` ID of the outcome being evaluated.

    - `processed_at: string`

      Timestamp when outcome evaluation started.

      format: date-time

  - `BetaManagedAgentsSpanOutcomeEvaluationOngoingEvent object`

    Periodic heartbeat emitted while an outcome evaluation cycle is in progress. Distinguishes 'evaluation is actively running' from 'evaluation is stuck' between the corresponding `span.outcome_evaluation_start` and `span.outcome_evaluation_end` events.

    - `type: "span.outcome_evaluation_ongoing"`

    - `id: string`

      Unique identifier for this event.

    - `iteration: number`

      0-indexed revision cycle, matching the corresponding `span.outcome_evaluation_start`.

      format: int32

    - `outcome_id: string`

      The `outc_` ID of the outcome being evaluated.

    - `processed_at: string`

      Timestamp when this heartbeat was emitted.

      format: date-time

  - `BetaManagedAgentsSpanOutcomeEvaluationEndEvent object`

    Emitted when an outcome evaluation cycle completes. Carries the verdict and aggregate token usage. A verdict of `needs_revision` means another evaluation cycle follows; `satisfied`, `max_iterations_reached`, `failed`, or `interrupted` are terminal — no further evaluation cycles follow.

    - `type: "span.outcome_evaluation_end"`

    - `id: string`

      Unique identifier for this event.

    - `explanation: string`

      Human-readable explanation of the verdict. For `needs_revision`, describes which criteria failed and why.

    - `iteration: number`

      0-indexed revision cycle, matching the corresponding `span.outcome_evaluation_start`.

      format: int32

    - `outcome_evaluation_start_id: string`

      The id of the corresponding `span.outcome_evaluation_start` event.

    - `outcome_id: string`

      The `outc_` ID of the outcome being evaluated.

    - `processed_at: string`

      Timestamp when outcome evaluation ended.

      format: date-time

    - `result: string`

      Evaluation verdict. 'satisfied': criteria met, session goes idle. 'needs_revision': criteria not met, another revision cycle follows. 'max_iterations_reached': evaluation budget exhausted with criteria still unmet — one final acknowledgment turn follows before the session goes idle, but no further evaluation runs. 'failed': grader determined the rubric does not apply to the deliverables. 'interrupted': user sent an interrupt while evaluation was in progress.

    - `usage: BetaManagedAgentsSpanModelUsage`

      Aggregate token usage for this evaluation cycle. Sums across all grader model requests within the cycle.

### Beta Managed Agents Bedrock Session Event Type

- `BetaManagedAgentsBedrockSessionEventType = "user.message" or "user.interrupt" or "user.tool_confirmation" or 33 more`

  The `type` of a session event on Amazon Bedrock.

  - `"user.message"`

  - `"user.interrupt"`

  - `"user.tool_confirmation"`

  - `"user.custom_tool_result"`

  - `"user.define_outcome"`

  - `"user.tool_result"`

  - `"system.message"`

  - `"agent.custom_tool_use"`

  - `"agent.message"`

  - `"agent.thinking"`

  - `"agent.mcp_tool_use"`

  - `"agent.mcp_tool_result"`

  - `"agent.tool_use"`

  - `"agent.tool_result"`

  - `"agent.thread_message_received"`

  - `"agent.thread_message_sent"`

  - `"agent.thread_context_compacted"`

  - `"session.error"`

  - `"session.status_rescheduled"`

  - `"session.status_running"`

  - `"session.status_idle"`

  - `"session.status_terminated"`

  - `"session.thread_created"`

  - `"session.thread_status_running"`

  - `"session.thread_status_idle"`

  - `"session.thread_status_terminated"`

  - `"session.thread_status_rescheduled"`

  - `"session.updated"`

  - `"session.usage"`

  - `"agent.mcp_elicitation"`

  - `"user.mcp_elicitation_response"`

  - `"span.model_request_start"`

  - `"span.model_request_end"`

  - `"span.outcome_evaluation_start"`

  - `"span.outcome_evaluation_ongoing"`

  - `"span.outcome_evaluation_end"`

### Beta Managed Agents Bedrock User Content Block

- `BetaManagedAgentsBedrockUserContentBlock = BetaManagedAgentsTextBlock or BetaManagedAgentsBedrockImageBlock or BetaManagedAgentsBedrockDocumentBlock`

  Content block in a user message. Can be `text`, `image`, or `document`.

  - `BetaManagedAgentsTextBlock object`

    Regular text content.

    - `type: "text"`

    - `text: string`

      The text content.

      minLength: 1

  - `BetaManagedAgentsBedrockImageBlock object`

    Image content, specified directly as base64 data. Amazon Bedrock does not take an image by URL or by file ID.

    - `type: "image"`

    - `source: BetaManagedAgentsBedrockImageSource`

      The source of the image data.

      - `BetaManagedAgentsBase64ImageSource object`

        Base64-encoded image data.

        - `type: "base64"`

        - `data: string`

          Base64-encoded image data.

          minLength: 1

        - `media_type: string`

          MIME type of the image (e.g., "image/png", "image/jpeg", "image/gif", "image/webp").

          minLength: 1

  - `BetaManagedAgentsBedrockDocumentBlock object`

    Document content, specified directly as base64 data or as text. Amazon Bedrock does not take a document by URL or by file ID. A base64 document must be a PDF, with `media_type` set to `application/pdf`.

    - `type: "document"`

    - `source: BetaManagedAgentsBedrockDocumentSource`

      The source of the document data.

      - `BetaManagedAgentsBase64DocumentSource object`

        Base64-encoded document data.

        - `type: "base64"`

        - `data: string`

          Base64-encoded document data.

          minLength: 1

        - `media_type: string`

          MIME type of the document (e.g., "application/pdf").

          minLength: 1

      - `BetaManagedAgentsPlainTextDocumentSource object`

        Plain text document content.

        - `type: "text"`

        - `data: string`

          The plain text content.

          minLength: 1

        - `media_type: "text/plain"`

          MIME type of the text content. Must be "text/plain".

    - `context: optional string or null`

      Additional context about the document for the model.

    - `title: optional string or null`

      The title of the document.

### Beta Managed Agents Bedrock User Custom Tool Result Event

- `BetaManagedAgentsBedrockUserCustomToolResultEvent object`

  Event sent by the client providing the result of a custom tool execution.

  - `type: "user.custom_tool_result"`

  - `id: string`

    Unique identifier for this event.

    pattern: ^sevt_(local_)?01[1-9A-HJ-NP-Za-km-z]{22}$

  - `custom_tool_use_id: string`

    The id of the `agent.custom_tool_use` event this result corresponds to. A `session.status_idle` event's `stop_reason.event_ids` field can also list the id, but that event can come much later, or never.

  - `sent_by: BetaManagedAgentsCallerIdentity or null`

    The caller that sent this event. Null when no sender was recorded.

    - `BetaManagedAgentsPersonActor object`

      A person who signed in through an identity provider.

      - `type: "person_actor"`

      - `issuer: string`

        The person's identity provider.

        maxLength: 512

      - `subject: string`

        The person's subject at that identity provider.

        maxLength: 1024

    - `BetaManagedAgentsRoleActor object`

      An IAM role.

      - `type: "role_actor"`

      - `arn: string`

        The IAM role's ARN.

        maxLength: 768

      - `role_id: string`

        The IAM role's unique ID.

        maxLength: 128

    - `BetaManagedAgentsIAMUserActor object`

      An IAM user.

      - `type: "iam_user_actor"`

      - `arn: string`

        The IAM user's ARN at the time of the request. Renaming the user changes its ARN and not its ID.

        maxLength: 768

      - `iam_user_id: string`

        The IAM user's unique ID.

        maxLength: 128

    - `BetaManagedAgentsRootUserActor object`

      The root user of an AWS account.

      - `type: "root_user_actor"`

      - `arn: string`

        The root user's ARN.

        maxLength: 768

  - `content: optional array of BetaManagedAgentsTextBlock or BetaManagedAgentsImageBlock or BetaManagedAgentsDocumentBlock or BetaManagedAgentsSearchResultBlock`

    The result content returned by the tool.

    - `BetaManagedAgentsTextBlock object`

      Regular text content.

      - `type: "text"`

      - `text: string`

        The text content.

        minLength: 1

    - `BetaManagedAgentsImageBlock object`

      Image content specified directly as base64 data or as a reference via a URL.

      - `type: "image"`

      - `source: BetaManagedAgentsBase64ImageSource or BetaManagedAgentsURLImageSource or BetaManagedAgentsFileImageSource`

        The source of the image data.

        - `BetaManagedAgentsBase64ImageSource object`

          Base64-encoded image data.

          - `type: "base64"`

          - `data: string`

            Base64-encoded image data.

            minLength: 1

          - `media_type: string`

            MIME type of the image (e.g., "image/png", "image/jpeg", "image/gif", "image/webp").

            minLength: 1

        - `BetaManagedAgentsURLImageSource object`

          Image referenced by URL.

          - `type: "url"`

          - `url: string`

            URL of the image to fetch.

            minLength: 1

        - `BetaManagedAgentsFileImageSource object`

          Image referenced by file ID.

          - `type: "file"`

          - `file_id: string`

            ID of a previously uploaded file.

            minLength: 1

    - `BetaManagedAgentsDocumentBlock object`

      Document content, either specified directly as base64 data, as text, or as a reference via a URL.

      - `type: "document"`

      - `source: BetaManagedAgentsBase64DocumentSource or BetaManagedAgentsPlainTextDocumentSource or BetaManagedAgentsURLDocumentSource or BetaManagedAgentsFileDocumentSource`

        The source of the document data.

        - `BetaManagedAgentsBase64DocumentSource object`

          Base64-encoded document data.

          - `type: "base64"`

          - `data: string`

            Base64-encoded document data.

            minLength: 1

          - `media_type: string`

            MIME type of the document (e.g., "application/pdf").

            minLength: 1

        - `BetaManagedAgentsPlainTextDocumentSource object`

          Plain text document content.

          - `type: "text"`

          - `data: string`

            The plain text content.

            minLength: 1

          - `media_type: "text/plain"`

            MIME type of the text content. Must be "text/plain".

        - `BetaManagedAgentsURLDocumentSource object`

          Document referenced by URL.

          - `type: "url"`

          - `url: string`

            URL of the document to fetch.

            minLength: 1

        - `BetaManagedAgentsFileDocumentSource object`

          Document referenced by file ID.

          - `type: "file"`

          - `file_id: string`

            ID of a previously uploaded file.

            minLength: 1

      - `context: optional string or null`

        Additional context about the document for the model.

      - `title: optional string or null`

        The title of the document.

    - `BetaManagedAgentsSearchResultBlock object`

      A block containing a web search result.

      - `type: "search_result"`

      - `citations: BetaManagedAgentsSearchResultCitations`

        Citation settings for this search result.

        - `enabled: boolean`

          Whether citations are enabled for this search result.

      - `content: array of BetaManagedAgentsSearchResultContent`

        Array of text content blocks from the search result.

        - `type: "text"`

        - `text: string`

          The text content.

          minLength: 1

      - `source: string`

        The URL source of the search result.

        minLength: 1

      - `title: string`

        The title of the search result.

        minLength: 1

  - `is_error: optional boolean`

    Whether the tool execution resulted in an error.

  - `processed_at: optional string`

    Timestamp when this result was processed. Omitted while the event is queued.

    format: date-time

  - `session_thread_id: optional string`

    Set by the server to the subagent thread this result was routed to. Omitted when it was routed to the primary thread.

    pattern: ^sthr_(local_)?01[1-9A-HJ-NP-Za-km-z]{22}$

### Beta Managed Agents Bedrock User Define Outcome Event

- `BetaManagedAgentsBedrockUserDefineOutcomeEvent object`

  A stored `user.define_outcome` event. It holds the server-generated `outcome_id` that the `span.outcome_evaluation_*` events reference. Amazon Bedrock does not support outcomes: a request that sends this event fails with a 400 error. When the error has details, `error.details.error_code` is `feature_unsupported_on_platform`.

  - `type: "user.define_outcome"`

  - `id: string`

    Unique identifier for this event.

    pattern: ^sevt_(local_)?01[1-9A-HJ-NP-Za-km-z]{22}$

  - `description: string`

    What the agent should produce. Copied from the input event.

  - `max_iterations: number or null`

    Evaluate-then-revise cycles before giving up. Null when the input event set none.

    format: int32

  - `outcome_id: string`

    Server-generated `outc_` ID for this outcome. Referenced by `span.outcome_evaluation_*` events and the session's `outcome_evaluations` list.

    pattern: ^outc_(local_)?01[1-9A-HJ-NP-Za-km-z]{22}$

  - `processed_at: string`

    The arrival time while the outcome waits, then the time the server processed the event.

    format: date-time

  - `rubric: BetaManagedAgentsFileRubric or BetaManagedAgentsTextRubric`

    How to grade the outcome.

    - `BetaManagedAgentsFileRubric object`

      Rubric referenced by a file uploaded via the Files API.

      - `type: "file"`

      - `file_id: string`

        ID of the rubric file.

    - `BetaManagedAgentsTextRubric object`

      Rubric content provided inline as text.

      - `type: "text"`

      - `content: string`

        Rubric content. Plain text or markdown — the grader treats it as freeform text.

  - `sent_by: BetaManagedAgentsCallerIdentity or null`

    The caller that sent this event. Null when no sender was recorded.

    - `BetaManagedAgentsPersonActor object`

      A person who signed in through an identity provider.

      - `type: "person_actor"`

      - `issuer: string`

        The person's identity provider.

        maxLength: 512

      - `subject: string`

        The person's subject at that identity provider.

        maxLength: 1024

    - `BetaManagedAgentsRoleActor object`

      An IAM role.

      - `type: "role_actor"`

      - `arn: string`

        The IAM role's ARN.

        maxLength: 768

      - `role_id: string`

        The IAM role's unique ID.

        maxLength: 128

    - `BetaManagedAgentsIAMUserActor object`

      An IAM user.

      - `type: "iam_user_actor"`

      - `arn: string`

        The IAM user's ARN at the time of the request. Renaming the user changes its ARN and not its ID.

        maxLength: 768

      - `iam_user_id: string`

        The IAM user's unique ID.

        maxLength: 128

    - `BetaManagedAgentsRootUserActor object`

      The root user of an AWS account.

      - `type: "root_user_actor"`

      - `arn: string`

        The root user's ARN.

        maxLength: 768

### Beta Managed Agents Bedrock User Interrupt Event

- `BetaManagedAgentsBedrockUserInterruptEvent object`

  An interrupt event that pauses agent execution and returns control to the user.

  - `type: "user.interrupt"`

  - `id: string`

    Unique identifier for this event.

    pattern: ^sevt_(local_)?01[1-9A-HJ-NP-Za-km-z]{22}$

  - `sent_by: BetaManagedAgentsCallerIdentity or null`

    The caller that sent this event. Null when no sender was recorded.

    - `BetaManagedAgentsPersonActor object`

      A person who signed in through an identity provider.

      - `type: "person_actor"`

      - `issuer: string`

        The person's identity provider.

        maxLength: 512

      - `subject: string`

        The person's subject at that identity provider.

        maxLength: 1024

    - `BetaManagedAgentsRoleActor object`

      An IAM role.

      - `type: "role_actor"`

      - `arn: string`

        The IAM role's ARN.

        maxLength: 768

      - `role_id: string`

        The IAM role's unique ID.

        maxLength: 128

    - `BetaManagedAgentsIAMUserActor object`

      An IAM user.

      - `type: "iam_user_actor"`

      - `arn: string`

        The IAM user's ARN at the time of the request. Renaming the user changes its ARN and not its ID.

        maxLength: 768

      - `iam_user_id: string`

        The IAM user's unique ID.

        maxLength: 128

    - `BetaManagedAgentsRootUserActor object`

      The root user of an AWS account.

      - `type: "root_user_actor"`

      - `arn: string`

        The root user's ARN.

        maxLength: 768

  - `processed_at: optional string`

    Timestamp when the interrupt was processed. Omitted while the event is queued.

    format: date-time

  - `session_thread_id: optional string`

    If absent, interrupts every non-archived thread in a multiagent session (or the primary alone in a single-agent session). If present, interrupts only the named thread.

    pattern: ^sthr_(local_)?01[1-9A-HJ-NP-Za-km-z]{22}$

### Beta Managed Agents Bedrock User MCP Elicitation Response Event

- `BetaManagedAgentsBedrockUserMCPElicitationResponseEvent object`

  An answer to an `agent.mcp_elicitation`, as the service returns it. The event list holds only the answer that the service applied. The response to your send-events request holds this event for every answer, even for an answer that the service did not apply.

  - `type: "user.mcp_elicitation_response"`

  - `id: string`

    Unique identifier for this event.

    pattern: ^sevt_(local_)?01[1-9A-HJ-NP-Za-km-z]{22}$

  - `mcp_elicitation_id: string`

    The id of the `agent.mcp_elicitation` event that this answers.

    pattern: ^sevt_(local_)?01[1-9A-HJ-NP-Za-km-z]{22}$

  - `processed_at: string or null`

    Timestamp when the service applied the answer. Null until then, so it is always null in the response to your send-events request.

    format: date-time

  - `response: BetaManagedAgentsBedrockMCPElicitationResponse`

    The answer. More types can be added: if you read a type that you do not recognize, treat the elicitation as answered.

    - `BetaManagedAgentsBedrockMCPElicitationAccept object`

      Send this in any of three cases: your application has completed the consent (see the parameters of `user.mcp_elicitation_response`), the person has already given the same consent at a different link, or the person needs a new link. The service then makes the tool call again with the same input, and writes no second `agent.mcp_tool_use` event. If the tool is by then removed or disabled, or the `mcp_servers` entry of that name has changed, the service does not make the call, and the tool call ends with an error result. If the first call already changed something, that change can happen twice. `accept` does not show that the consent succeeded: only the MCP server knows that, and it can ask again with a new `agent.mcp_elicitation`.

      - `type: "accept"`

    - `BetaManagedAgentsBedrockMCPElicitationDecline object`

      The person said no. The tool call ends with an error result.

      - `type: "decline"`

    - `BetaManagedAgentsBedrockMCPElicitationCancel object`

      The person left without choosing. The tool call ends with an error result.

      - `type: "cancel"`

  - `sent_by: BetaManagedAgentsCallerIdentity or null`

    The caller that sent this event. Null when no sender was recorded.

    - `BetaManagedAgentsPersonActor object`

      A person who signed in through an identity provider.

      - `type: "person_actor"`

      - `issuer: string`

        The person's identity provider.

        maxLength: 512

      - `subject: string`

        The person's subject at that identity provider.

        maxLength: 1024

    - `BetaManagedAgentsRoleActor object`

      An IAM role.

      - `type: "role_actor"`

      - `arn: string`

        The IAM role's ARN.

        maxLength: 768

      - `role_id: string`

        The IAM role's unique ID.

        maxLength: 128

    - `BetaManagedAgentsIAMUserActor object`

      An IAM user.

      - `type: "iam_user_actor"`

      - `arn: string`

        The IAM user's ARN at the time of the request. Renaming the user changes its ARN and not its ID.

        maxLength: 768

      - `iam_user_id: string`

        The IAM user's unique ID.

        maxLength: 128

    - `BetaManagedAgentsRootUserActor object`

      The root user of an AWS account.

      - `type: "root_user_actor"`

      - `arn: string`

        The root user's ARN.

        maxLength: 768

  - `session_thread_id: string or null`

    The id of the child thread that waited. Null if the primary thread made the call. It can also be null in the response to your send-events request, for an answer that the service did not apply. This event is in the primary thread's stream.

    pattern: ^sthr_(local_)?01[1-9A-HJ-NP-Za-km-z]{22}$

### Beta Managed Agents Bedrock User MCP Elicitation Response Event Params

- `BetaManagedAgentsBedrockUserMCPElicitationResponseEventParams object`

  Parameters for answering an `agent.mcp_elicitation` event. Your application must send it while signed in as the person who created the session. Signing in at the link does not complete a consent: after it, the browser returns to your application, and your application reports that return on a route that AWS defines, with the credentials of whoever is signed in to your application in that browser.

  Send `accept` after that step, or in the other cases that `accept` lists. Amazon Bedrock can also send `accept` after that step, as the person. A second answer has no effect, so your application can always send its own. Send `decline` if the person says no, and `cancel` if the person leaves without choosing. An answer, an interrupt, an archive or a delete does not disable the link or take back a consent.

  The service applies only the first answer. A 200 response does not show that the service applied your answer. On a session that accepts events, a repeated answer gets a 200 response, and so does an answer after the call has ended. To find the applied answer, look in the session's event list, not a child thread's, for an event with this `mcp_elicitation_id`. If there is none, the elicitation still waits only if its id is in `stop_reason.event_ids` of the latest status event of a thread that is not `terminated`.

  A send-events request that holds this event can also hold other `user.mcp_elicitation_response` events and `user.interrupt` events, and fails with a 400 error if it holds any other type. Events apply in the order sent, so an `accept` followed by a `user.interrupt` that reaches the thread makes no tool call. If the service does not support MCP elicitation, a request that holds this event fails with a 400 error.

  - `type: "user.mcp_elicitation_response"`

  - `mcp_elicitation_id: string`

    The id of the `agent.mcp_elicitation` event to answer. 1-128 characters, starting with `sevt_`. An id that matches no such event in the session fails with a 400 error. When the error has details, `error.details.error_code` is `mcp_elicitation_not_found`.

    minLength: 1, maxLength: 128, pattern: ^sevt_

  - `response: BetaManagedAgentsBedrockMCPElicitationResponse`

    The answer, as an object with `type` set to `accept`, `decline` or `cancel`, for example `{"type": "accept"}`.

    - `BetaManagedAgentsBedrockMCPElicitationAccept object`

      Send this in any of three cases: your application has completed the consent (see the parameters of `user.mcp_elicitation_response`), the person has already given the same consent at a different link, or the person needs a new link. The service then makes the tool call again with the same input, and writes no second `agent.mcp_tool_use` event. If the tool is by then removed or disabled, or the `mcp_servers` entry of that name has changed, the service does not make the call, and the tool call ends with an error result. If the first call already changed something, that change can happen twice. `accept` does not show that the consent succeeded: only the MCP server knows that, and it can ask again with a new `agent.mcp_elicitation`.

      - `type: "accept"`

    - `BetaManagedAgentsBedrockMCPElicitationDecline object`

      The person said no. The tool call ends with an error result.

      - `type: "decline"`

    - `BetaManagedAgentsBedrockMCPElicitationCancel object`

      The person left without choosing. The tool call ends with an error result.

      - `type: "cancel"`

### Beta Managed Agents Bedrock User Message Event

- `BetaManagedAgentsBedrockUserMessageEvent object`

  A user message event in the session conversation.

  - `type: "user.message"`

  - `id: string`

    Unique identifier for this event.

    pattern: ^sevt_(local_)?01[1-9A-HJ-NP-Za-km-z]{22}$

  - `content: array of BetaManagedAgentsTextBlock or BetaManagedAgentsImageBlock or BetaManagedAgentsDocumentBlock or BetaManagedAgentsRedactedBlock`

    Array of content blocks comprising the user message.

    - `BetaManagedAgentsTextBlock object`

      Regular text content.

      - `type: "text"`

      - `text: string`

        The text content.

        minLength: 1

    - `BetaManagedAgentsImageBlock object`

      Image content specified directly as base64 data or as a reference via a URL.

      - `type: "image"`

      - `source: BetaManagedAgentsBase64ImageSource or BetaManagedAgentsURLImageSource or BetaManagedAgentsFileImageSource`

        The source of the image data.

        - `BetaManagedAgentsBase64ImageSource object`

          Base64-encoded image data.

          - `type: "base64"`

          - `data: string`

            Base64-encoded image data.

            minLength: 1

          - `media_type: string`

            MIME type of the image (e.g., "image/png", "image/jpeg", "image/gif", "image/webp").

            minLength: 1

        - `BetaManagedAgentsURLImageSource object`

          Image referenced by URL.

          - `type: "url"`

          - `url: string`

            URL of the image to fetch.

            minLength: 1

        - `BetaManagedAgentsFileImageSource object`

          Image referenced by file ID.

          - `type: "file"`

          - `file_id: string`

            ID of a previously uploaded file.

            minLength: 1

    - `BetaManagedAgentsDocumentBlock object`

      Document content, either specified directly as base64 data, as text, or as a reference via a URL.

      - `type: "document"`

      - `source: BetaManagedAgentsBase64DocumentSource or BetaManagedAgentsPlainTextDocumentSource or BetaManagedAgentsURLDocumentSource or BetaManagedAgentsFileDocumentSource`

        The source of the document data.

        - `BetaManagedAgentsBase64DocumentSource object`

          Base64-encoded document data.

          - `type: "base64"`

          - `data: string`

            Base64-encoded document data.

            minLength: 1

          - `media_type: string`

            MIME type of the document (e.g., "application/pdf").

            minLength: 1

        - `BetaManagedAgentsPlainTextDocumentSource object`

          Plain text document content.

          - `type: "text"`

          - `data: string`

            The plain text content.

            minLength: 1

          - `media_type: "text/plain"`

            MIME type of the text content. Must be "text/plain".

        - `BetaManagedAgentsURLDocumentSource object`

          Document referenced by URL.

          - `type: "url"`

          - `url: string`

            URL of the document to fetch.

            minLength: 1

        - `BetaManagedAgentsFileDocumentSource object`

          Document referenced by file ID.

          - `type: "file"`

          - `file_id: string`

            ID of a previously uploaded file.

            minLength: 1

      - `context: optional string or null`

        Additional context about the document for the model.

      - `title: optional string or null`

        The title of the document.

    - `BetaManagedAgentsRedactedBlock object`

      Placeholder for content withheld by Anthropic model policy.

      - `type: "redacted"`

  - `sent_by: BetaManagedAgentsCallerIdentity or null`

    The caller that sent this event. Null when no sender was recorded.

    - `BetaManagedAgentsPersonActor object`

      A person who signed in through an identity provider.

      - `type: "person_actor"`

      - `issuer: string`

        The person's identity provider.

        maxLength: 512

      - `subject: string`

        The person's subject at that identity provider.

        maxLength: 1024

    - `BetaManagedAgentsRoleActor object`

      An IAM role.

      - `type: "role_actor"`

      - `arn: string`

        The IAM role's ARN.

        maxLength: 768

      - `role_id: string`

        The IAM role's unique ID.

        maxLength: 128

    - `BetaManagedAgentsIAMUserActor object`

      An IAM user.

      - `type: "iam_user_actor"`

      - `arn: string`

        The IAM user's ARN at the time of the request. Renaming the user changes its ARN and not its ID.

        maxLength: 768

      - `iam_user_id: string`

        The IAM user's unique ID.

        maxLength: 128

    - `BetaManagedAgentsRootUserActor object`

      The root user of an AWS account.

      - `type: "root_user_actor"`

      - `arn: string`

        The root user's ARN.

        maxLength: 768

  - `processed_at: optional string`

    Timestamp when the agent finished processing this message. Omitted while the event is queued.

    format: date-time

### Beta Managed Agents Bedrock User Message Event Params

- `BetaManagedAgentsBedrockUserMessageEventParams object`

  Parameters for sending a user message to the session.

  - `type: "user.message"`

  - `content: array of BetaManagedAgentsBedrockUserContentBlock`

    Array of content blocks for the user message.

    - `BetaManagedAgentsTextBlock object`

      Regular text content.

      - `type: "text"`

      - `text: string`

        The text content.

        minLength: 1

    - `BetaManagedAgentsBedrockImageBlock object`

      Image content, specified directly as base64 data. Amazon Bedrock does not take an image by URL or by file ID.

      - `type: "image"`

      - `source: BetaManagedAgentsBedrockImageSource`

        The source of the image data.

        - `BetaManagedAgentsBase64ImageSource object`

          Base64-encoded image data.

          - `type: "base64"`

          - `data: string`

            Base64-encoded image data.

            minLength: 1

          - `media_type: string`

            MIME type of the image (e.g., "image/png", "image/jpeg", "image/gif", "image/webp").

            minLength: 1

    - `BetaManagedAgentsBedrockDocumentBlock object`

      Document content, specified directly as base64 data or as text. Amazon Bedrock does not take a document by URL or by file ID. A base64 document must be a PDF, with `media_type` set to `application/pdf`.

      - `type: "document"`

      - `source: BetaManagedAgentsBedrockDocumentSource`

        The source of the document data.

        - `BetaManagedAgentsBase64DocumentSource object`

          Base64-encoded document data.

          - `type: "base64"`

          - `data: string`

            Base64-encoded document data.

            minLength: 1

          - `media_type: string`

            MIME type of the document (e.g., "application/pdf").

            minLength: 1

        - `BetaManagedAgentsPlainTextDocumentSource object`

          Plain text document content.

          - `type: "text"`

          - `data: string`

            The plain text content.

            minLength: 1

          - `media_type: "text/plain"`

            MIME type of the text content. Must be "text/plain".

      - `context: optional string or null`

        Additional context about the document for the model.

      - `title: optional string or null`

        The title of the document.

### Beta Managed Agents Bedrock User Tool Confirmation Event

- `BetaManagedAgentsBedrockUserToolConfirmationEvent object`

  A tool confirmation event that approves or denies a pending tool execution.

  - `type: "user.tool_confirmation"`

  - `id: string`

    Unique identifier for this event.

    pattern: ^sevt_(local_)?01[1-9A-HJ-NP-Za-km-z]{22}$

  - `result: "allow" or "deny"`

    The confirmation result: 'allow' or 'deny'.

    - `"allow"`

    - `"deny"`

  - `sent_by: BetaManagedAgentsCallerIdentity or null`

    The caller that sent this event. Null when no sender was recorded.

    - `BetaManagedAgentsPersonActor object`

      A person who signed in through an identity provider.

      - `type: "person_actor"`

      - `issuer: string`

        The person's identity provider.

        maxLength: 512

      - `subject: string`

        The person's subject at that identity provider.

        maxLength: 1024

    - `BetaManagedAgentsRoleActor object`

      An IAM role.

      - `type: "role_actor"`

      - `arn: string`

        The IAM role's ARN.

        maxLength: 768

      - `role_id: string`

        The IAM role's unique ID.

        maxLength: 128

    - `BetaManagedAgentsIAMUserActor object`

      An IAM user.

      - `type: "iam_user_actor"`

      - `arn: string`

        The IAM user's ARN at the time of the request. Renaming the user changes its ARN and not its ID.

        maxLength: 768

      - `iam_user_id: string`

        The IAM user's unique ID.

        maxLength: 128

    - `BetaManagedAgentsRootUserActor object`

      The root user of an AWS account.

      - `type: "root_user_actor"`

      - `arn: string`

        The root user's ARN.

        maxLength: 768

  - `tool_use_id: string`

    The id of the `agent.tool_use`, `agent.mcp_tool_use` or `agent.custom_tool_use` event this confirmation answers. That event has `evaluated_permission` `ask`. A `session.status_idle` event's `stop_reason.event_ids` field can also list the id, but that event can come much later, or never.

    pattern: ^(sevt_|toolu_)[A-Za-z0-9_-]+$

  - `deny_message: optional string`

    Message providing context for a 'deny' decision.

  - `processed_at: optional string`

    Timestamp when the confirmation was processed. Omitted while the event is queued.

    format: date-time

  - `session_thread_id: optional string`

    Set by the server to the subagent thread this confirmation was routed to. Omitted when it was routed to the primary thread.

    pattern: ^sthr_(local_)?01[1-9A-HJ-NP-Za-km-z]{22}$

### Beta Managed Agents Mount Path Conflict Error Object

- `BetaManagedAgentsMountPathConflictErrorObject object`

  The `mount_path` of an `s3_mount` or `s3_object` is at, above, or under a mount the sandbox already holds. An `s3_object` under storage kept for this session alone, such as AgentCore session storage, is not a conflict. A retry cannot clear the conflict: create a new session with another path, or change the sandbox.

  - `type: "mount_path_conflict_error"`

  - `message: string`

    Human-readable error description.

  - `path: string or null`

    The `mount_path` of the entry that failed. Null when it could not be identified.

  - `retry_status: BetaManagedAgentsRetryStatusRetrying or BetaManagedAgentsRetryStatusExhausted or BetaManagedAgentsRetryStatusTerminal`

    What the client should do next. Always `exhausted`. Create a new session with another path, or change the sandbox. This error can end a running turn with the stop reason `retries_exhausted`. If the session is already idle, it keeps its stop reason, and no `session.status_idle` event follows.

    - `BetaManagedAgentsRetryStatusRetrying object`

      The server is retrying automatically. Client should wait; the same error type may fire again as retrying, then once as exhausted when the retry budget runs out.

      - `type: "retrying"`

    - `BetaManagedAgentsRetryStatusExhausted object`

      This turn is dead and the session returns to idle. Client may send a new prompt. User messages that the agent has not yet read stay queued for a later turn. If the session has `async_tools` enabled, it can stay `running` with no time limit. The client can send a new prompt before it goes idle, which can end open tool calls. It can also go idle with `requires_action` if a tool call still waits on the client.

      - `type: "exhausted"`

    - `BetaManagedAgentsRetryStatusTerminal object`

      The session encountered a terminal error and will transition to `terminated` state.

      - `type: "terminal"`

### Beta Managed Agents S3 Access Denied Error Object

- `BetaManagedAgentsS3AccessDeniedErrorObject object`

  S3 refused the sandbox's execution role, or the bucket does not belong to the account that created the session. No tool runs in the sandbox until it starts successfully.

  - `type: "s3_access_denied_error"`

  - `message: string`

    Human-readable error description.

  - `path: string or null`

    The `mount_path` of the entry that failed. Null when it could not be identified.

  - `retry_status: BetaManagedAgentsRetryStatusRetrying or BetaManagedAgentsRetryStatusExhausted or BetaManagedAgentsRetryStatusTerminal`

    What the client should do next. Always `exhausted`. Fix the cause before trying again. This error can end a running turn with the stop reason `retries_exhausted`. To retry, send a new message, which tries the mounts and copies again. Messages the session already accepted are kept, so do not send them again. If the session is already idle, it keeps its stop reason, and no `session.status_idle` event follows.

    - `BetaManagedAgentsRetryStatusRetrying object`

      The server is retrying automatically. Client should wait; the same error type may fire again as retrying, then once as exhausted when the retry budget runs out.

      - `type: "retrying"`

    - `BetaManagedAgentsRetryStatusExhausted object`

      This turn is dead and the session returns to idle. Client may send a new prompt. User messages that the agent has not yet read stay queued for a later turn. If the session has `async_tools` enabled, it can stay `running` with no time limit. The client can send a new prompt before it goes idle, which can end open tool calls. It can also go idle with `requires_action` if a tool call still waits on the client.

      - `type: "exhausted"`

    - `BetaManagedAgentsRetryStatusTerminal object`

      The session encountered a terminal error and will transition to `terminated` state.

      - `type: "terminal"`

### Beta Managed Agents S3 Copy Error Object

- `BetaManagedAgentsS3CopyErrorObject object`

  A copy failed, and no more specific error type describes the cause. An object over the `s3_object` size limits is one such cause. No tool runs in the sandbox until it starts successfully.

  - `type: "s3_copy_error"`

  - `message: string`

    Human-readable error description.

  - `path: string or null`

    The `mount_path` of the entry that failed. Null when it could not be identified.

  - `retry_status: BetaManagedAgentsRetryStatusRetrying or BetaManagedAgentsRetryStatusExhausted or BetaManagedAgentsRetryStatusTerminal`

    What the client should do next. Always `exhausted`. Fix the cause before trying again. This error can end a running turn with the stop reason `retries_exhausted`. To retry, send a new message, which tries the mounts and copies again. Messages the session already accepted are kept, so do not send them again. If the session is already idle, it keeps its stop reason, and no `session.status_idle` event follows.

    - `BetaManagedAgentsRetryStatusRetrying object`

      The server is retrying automatically. Client should wait; the same error type may fire again as retrying, then once as exhausted when the retry budget runs out.

      - `type: "retrying"`

    - `BetaManagedAgentsRetryStatusExhausted object`

      This turn is dead and the session returns to idle. Client may send a new prompt. User messages that the agent has not yet read stay queued for a later turn. If the session has `async_tools` enabled, it can stay `running` with no time limit. The client can send a new prompt before it goes idle, which can end open tool calls. It can also go idle with `requires_action` if a tool call still waits on the client.

      - `type: "exhausted"`

    - `BetaManagedAgentsRetryStatusTerminal object`

      The session encountered a terminal error and will transition to `terminated` state.

      - `type: "terminal"`

### Beta Managed Agents S3 Mount Error Object

- `BetaManagedAgentsS3MountErrorObject object`

  A mount failed, and no more specific error type describes the cause. It can also be sent, with a null `path`, when the sandbox is not ready in time. No tool runs in the sandbox until it starts successfully.

  - `type: "s3_mount_error"`

  - `message: string`

    Human-readable error description.

  - `path: string or null`

    The `mount_path` of the entry that failed. Null when it could not be identified.

  - `retry_status: BetaManagedAgentsRetryStatusRetrying or BetaManagedAgentsRetryStatusExhausted or BetaManagedAgentsRetryStatusTerminal`

    What the client should do next. Always `exhausted`. Fix the cause, if there is one, before trying again. This error can end a running turn with the stop reason `retries_exhausted`. To retry, send a new message, which tries the mounts and copies again. Messages the session already accepted are kept, so do not send them again. If the session is already idle, it keeps its stop reason, and no `session.status_idle` event follows. If the sandbox stopped while a tool call was running and the retry fails too, create a new session.

    - `BetaManagedAgentsRetryStatusRetrying object`

      The server is retrying automatically. Client should wait; the same error type may fire again as retrying, then once as exhausted when the retry budget runs out.

      - `type: "retrying"`

    - `BetaManagedAgentsRetryStatusExhausted object`

      This turn is dead and the session returns to idle. Client may send a new prompt. User messages that the agent has not yet read stay queued for a later turn. If the session has `async_tools` enabled, it can stay `running` with no time limit. The client can send a new prompt before it goes idle, which can end open tool calls. It can also go idle with `requires_action` if a tool call still waits on the client.

      - `type: "exhausted"`

    - `BetaManagedAgentsRetryStatusTerminal object`

      The session encountered a terminal error and will transition to `terminated` state.

      - `type: "terminal"`

### Beta Managed Agents S3 Not Found Error Object

- `BetaManagedAgentsS3NotFoundErrorObject object`

  The bucket of a mount, or the object of a copy, does not exist. No tool runs in the sandbox until it starts successfully.

  - `type: "s3_not_found_error"`

  - `message: string`

    Human-readable error description.

  - `path: string or null`

    The `mount_path` of the entry that failed. Null when it could not be identified.

  - `retry_status: BetaManagedAgentsRetryStatusRetrying or BetaManagedAgentsRetryStatusExhausted or BetaManagedAgentsRetryStatusTerminal`

    What the client should do next. Always `exhausted`. Fix the cause before trying again. This error can end a running turn with the stop reason `retries_exhausted`. To retry, send a new message, which tries the mounts and copies again. Messages the session already accepted are kept, so do not send them again. If the session is already idle, it keeps its stop reason, and no `session.status_idle` event follows.

    - `BetaManagedAgentsRetryStatusRetrying object`

      The server is retrying automatically. Client should wait; the same error type may fire again as retrying, then once as exhausted when the retry budget runs out.

      - `type: "retrying"`

    - `BetaManagedAgentsRetryStatusExhausted object`

      This turn is dead and the session returns to idle. Client may send a new prompt. User messages that the agent has not yet read stay queued for a later turn. If the session has `async_tools` enabled, it can stay `running` with no time limit. The client can send a new prompt before it goes idle, which can end open tool calls. It can also go idle with `requires_action` if a tool call still waits on the client.

      - `type: "exhausted"`

    - `BetaManagedAgentsRetryStatusTerminal object`

      The session encountered a terminal error and will transition to `terminated` state.

      - `type: "terminal"`

### Beta Managed Agents Send Bedrock Session Events

- `BetaManagedAgentsSendBedrockSessionEvents object`

  Events that were successfully sent to the session.

  - `data: array of BetaManagedAgentsBedrockInputEvent`

    Sent events

    - `BetaManagedAgentsBedrockUserMessageEvent object`

      A user message event in the session conversation.

      - `type: "user.message"`

      - `id: string`

        Unique identifier for this event.

        pattern: ^sevt_(local_)?01[1-9A-HJ-NP-Za-km-z]{22}$

      - `content: array of BetaManagedAgentsTextBlock or BetaManagedAgentsImageBlock or BetaManagedAgentsDocumentBlock or BetaManagedAgentsRedactedBlock`

        Array of content blocks comprising the user message.

        - `BetaManagedAgentsTextBlock object`

          Regular text content.

          - `type: "text"`

          - `text: string`

            The text content.

            minLength: 1

        - `BetaManagedAgentsImageBlock object`

          Image content specified directly as base64 data or as a reference via a URL.

          - `type: "image"`

          - `source: BetaManagedAgentsBase64ImageSource or BetaManagedAgentsURLImageSource or BetaManagedAgentsFileImageSource`

            The source of the image data.

            - `BetaManagedAgentsBase64ImageSource object`

              Base64-encoded image data.

              - `type: "base64"`

              - `data: string`

                Base64-encoded image data.

                minLength: 1

              - `media_type: string`

                MIME type of the image (e.g., "image/png", "image/jpeg", "image/gif", "image/webp").

                minLength: 1

            - `BetaManagedAgentsURLImageSource object`

              Image referenced by URL.

              - `type: "url"`

              - `url: string`

                URL of the image to fetch.

                minLength: 1

            - `BetaManagedAgentsFileImageSource object`

              Image referenced by file ID.

              - `type: "file"`

              - `file_id: string`

                ID of a previously uploaded file.

                minLength: 1

        - `BetaManagedAgentsDocumentBlock object`

          Document content, either specified directly as base64 data, as text, or as a reference via a URL.

          - `type: "document"`

          - `source: BetaManagedAgentsBase64DocumentSource or BetaManagedAgentsPlainTextDocumentSource or BetaManagedAgentsURLDocumentSource or BetaManagedAgentsFileDocumentSource`

            The source of the document data.

            - `BetaManagedAgentsBase64DocumentSource object`

              Base64-encoded document data.

              - `type: "base64"`

              - `data: string`

                Base64-encoded document data.

                minLength: 1

              - `media_type: string`

                MIME type of the document (e.g., "application/pdf").

                minLength: 1

            - `BetaManagedAgentsPlainTextDocumentSource object`

              Plain text document content.

              - `type: "text"`

              - `data: string`

                The plain text content.

                minLength: 1

              - `media_type: "text/plain"`

                MIME type of the text content. Must be "text/plain".

            - `BetaManagedAgentsURLDocumentSource object`

              Document referenced by URL.

              - `type: "url"`

              - `url: string`

                URL of the document to fetch.

                minLength: 1

            - `BetaManagedAgentsFileDocumentSource object`

              Document referenced by file ID.

              - `type: "file"`

              - `file_id: string`

                ID of a previously uploaded file.

                minLength: 1

          - `context: optional string or null`

            Additional context about the document for the model.

          - `title: optional string or null`

            The title of the document.

        - `BetaManagedAgentsRedactedBlock object`

          Placeholder for content withheld by Anthropic model policy.

          - `type: "redacted"`

      - `sent_by: BetaManagedAgentsCallerIdentity or null`

        The caller that sent this event. Null when no sender was recorded.

        - `BetaManagedAgentsPersonActor object`

          A person who signed in through an identity provider.

          - `type: "person_actor"`

          - `issuer: string`

            The person's identity provider.

            maxLength: 512

          - `subject: string`

            The person's subject at that identity provider.

            maxLength: 1024

        - `BetaManagedAgentsRoleActor object`

          An IAM role.

          - `type: "role_actor"`

          - `arn: string`

            The IAM role's ARN.

            maxLength: 768

          - `role_id: string`

            The IAM role's unique ID.

            maxLength: 128

        - `BetaManagedAgentsIAMUserActor object`

          An IAM user.

          - `type: "iam_user_actor"`

          - `arn: string`

            The IAM user's ARN at the time of the request. Renaming the user changes its ARN and not its ID.

            maxLength: 768

          - `iam_user_id: string`

            The IAM user's unique ID.

            maxLength: 128

        - `BetaManagedAgentsRootUserActor object`

          The root user of an AWS account.

          - `type: "root_user_actor"`

          - `arn: string`

            The root user's ARN.

            maxLength: 768

      - `processed_at: optional string`

        Timestamp when the agent finished processing this message. Omitted while the event is queued.

        format: date-time

    - `BetaManagedAgentsBedrockUserInterruptEvent object`

      An interrupt event that pauses agent execution and returns control to the user.

      - `type: "user.interrupt"`

      - `id: string`

        Unique identifier for this event.

        pattern: ^sevt_(local_)?01[1-9A-HJ-NP-Za-km-z]{22}$

      - `sent_by: BetaManagedAgentsCallerIdentity or null`

        The caller that sent this event. Null when no sender was recorded.

      - `processed_at: optional string`

        Timestamp when the interrupt was processed. Omitted while the event is queued.

        format: date-time

      - `session_thread_id: optional string`

        If absent, interrupts every non-archived thread in a multiagent session (or the primary alone in a single-agent session). If present, interrupts only the named thread.

        pattern: ^sthr_(local_)?01[1-9A-HJ-NP-Za-km-z]{22}$

    - `BetaManagedAgentsBedrockUserToolConfirmationEvent object`

      A tool confirmation event that approves or denies a pending tool execution.

      - `type: "user.tool_confirmation"`

      - `id: string`

        Unique identifier for this event.

        pattern: ^sevt_(local_)?01[1-9A-HJ-NP-Za-km-z]{22}$

      - `result: "allow" or "deny"`

        The confirmation result: 'allow' or 'deny'.

        - `"allow"`

        - `"deny"`

      - `sent_by: BetaManagedAgentsCallerIdentity or null`

        The caller that sent this event. Null when no sender was recorded.

      - `tool_use_id: string`

        The id of the `agent.tool_use`, `agent.mcp_tool_use` or `agent.custom_tool_use` event this confirmation answers. That event has `evaluated_permission` `ask`. A `session.status_idle` event's `stop_reason.event_ids` field can also list the id, but that event can come much later, or never.

        pattern: ^(sevt_|toolu_)[A-Za-z0-9_-]+$

      - `deny_message: optional string`

        Message providing context for a 'deny' decision.

      - `processed_at: optional string`

        Timestamp when the confirmation was processed. Omitted while the event is queued.

        format: date-time

      - `session_thread_id: optional string`

        Set by the server to the subagent thread this confirmation was routed to. Omitted when it was routed to the primary thread.

        pattern: ^sthr_(local_)?01[1-9A-HJ-NP-Za-km-z]{22}$

    - `BetaManagedAgentsBedrockUserCustomToolResultEvent object`

      Event sent by the client providing the result of a custom tool execution.

      - `type: "user.custom_tool_result"`

      - `id: string`

        Unique identifier for this event.

        pattern: ^sevt_(local_)?01[1-9A-HJ-NP-Za-km-z]{22}$

      - `custom_tool_use_id: string`

        The id of the `agent.custom_tool_use` event this result corresponds to. A `session.status_idle` event's `stop_reason.event_ids` field can also list the id, but that event can come much later, or never.

      - `sent_by: BetaManagedAgentsCallerIdentity or null`

        The caller that sent this event. Null when no sender was recorded.

      - `content: optional array of BetaManagedAgentsTextBlock or BetaManagedAgentsImageBlock or BetaManagedAgentsDocumentBlock or BetaManagedAgentsSearchResultBlock`

        The result content returned by the tool.

        - `BetaManagedAgentsTextBlock object`

          Regular text content.

        - `BetaManagedAgentsImageBlock object`

          Image content specified directly as base64 data or as a reference via a URL.

        - `BetaManagedAgentsDocumentBlock object`

          Document content, either specified directly as base64 data, as text, or as a reference via a URL.

        - `BetaManagedAgentsSearchResultBlock object`

          A block containing a web search result.

          - `type: "search_result"`

          - `citations: BetaManagedAgentsSearchResultCitations`

            Citation settings for this search result.

            - `enabled: boolean`

              Whether citations are enabled for this search result.

          - `content: array of BetaManagedAgentsSearchResultContent`

            Array of text content blocks from the search result.

            - `type: "text"`

            - `text: string`

              The text content.

              minLength: 1

          - `source: string`

            The URL source of the search result.

            minLength: 1

          - `title: string`

            The title of the search result.

            minLength: 1

      - `is_error: optional boolean`

        Whether the tool execution resulted in an error.

      - `processed_at: optional string`

        Timestamp when this result was processed. Omitted while the event is queued.

        format: date-time

      - `session_thread_id: optional string`

        Set by the server to the subagent thread this result was routed to. Omitted when it was routed to the primary thread.

        pattern: ^sthr_(local_)?01[1-9A-HJ-NP-Za-km-z]{22}$

    - `BetaManagedAgentsBedrockSystemMessageEvent object`

      A mid-conversation system message event. Carries system-role content that is appended to the session as a `role: "system"` turn.

      - `type: "system.message"`

      - `id: string`

        Unique identifier for this event.

        pattern: ^sevt_(local_)?01[1-9A-HJ-NP-Za-km-z]{22}$

      - `content: array of BetaManagedAgentsSystemContentBlock`

        System content blocks. Text-only.

        - `type: "text"`

        - `text: string`

          The text content.

          minLength: 1

      - `sent_by: BetaManagedAgentsCallerIdentity or null`

        The caller that sent this event. Null when no sender was recorded.

      - `processed_at: optional string`

        Timestamp when this system message was processed. Omitted while the event is queued.

        format: date-time

    - `BetaManagedAgentsBedrockUserMCPElicitationResponseEvent object`

      An answer to an `agent.mcp_elicitation`, as the service returns it. The event list holds only the answer that the service applied. The response to your send-events request holds this event for every answer, even for an answer that the service did not apply.

      - `type: "user.mcp_elicitation_response"`

      - `id: string`

        Unique identifier for this event.

        pattern: ^sevt_(local_)?01[1-9A-HJ-NP-Za-km-z]{22}$

      - `mcp_elicitation_id: string`

        The id of the `agent.mcp_elicitation` event that this answers.

        pattern: ^sevt_(local_)?01[1-9A-HJ-NP-Za-km-z]{22}$

      - `processed_at: string or null`

        Timestamp when the service applied the answer. Null until then, so it is always null in the response to your send-events request.

        format: date-time

      - `response: BetaManagedAgentsBedrockMCPElicitationResponse`

        The answer. More types can be added: if you read a type that you do not recognize, treat the elicitation as answered.

        - `BetaManagedAgentsBedrockMCPElicitationAccept object`

          Send this in any of three cases: your application has completed the consent (see the parameters of `user.mcp_elicitation_response`), the person has already given the same consent at a different link, or the person needs a new link. The service then makes the tool call again with the same input, and writes no second `agent.mcp_tool_use` event. If the tool is by then removed or disabled, or the `mcp_servers` entry of that name has changed, the service does not make the call, and the tool call ends with an error result. If the first call already changed something, that change can happen twice. `accept` does not show that the consent succeeded: only the MCP server knows that, and it can ask again with a new `agent.mcp_elicitation`.

          - `type: "accept"`

        - `BetaManagedAgentsBedrockMCPElicitationDecline object`

          The person said no. The tool call ends with an error result.

          - `type: "decline"`

        - `BetaManagedAgentsBedrockMCPElicitationCancel object`

          The person left without choosing. The tool call ends with an error result.

          - `type: "cancel"`

      - `sent_by: BetaManagedAgentsCallerIdentity or null`

        The caller that sent this event. Null when no sender was recorded.

      - `session_thread_id: string or null`

        The id of the child thread that waited. Null if the primary thread made the call. It can also be null in the response to your send-events request, for an answer that the service did not apply. This event is in the primary thread's stream.

        pattern: ^sthr_(local_)?01[1-9A-HJ-NP-Za-km-z]{22}$

### Beta Managed Agents Stream Bedrock Session Events

- `BetaManagedAgentsStreamBedrockSessionEvents = BetaManagedAgentsBedrockUserMessageEvent or BetaManagedAgentsBedrockUserInterruptEvent or BetaManagedAgentsBedrockUserToolConfirmationEvent or 36 more`

  Server-sent event in the session stream.

  - `BetaManagedAgentsBedrockUserMessageEvent object`

    A user message event in the session conversation.

    - `type: "user.message"`

    - `id: string`

      Unique identifier for this event.

      pattern: ^sevt_(local_)?01[1-9A-HJ-NP-Za-km-z]{22}$

    - `content: array of BetaManagedAgentsTextBlock or BetaManagedAgentsImageBlock or BetaManagedAgentsDocumentBlock or BetaManagedAgentsRedactedBlock`

      Array of content blocks comprising the user message.

      - `BetaManagedAgentsTextBlock object`

        Regular text content.

        - `type: "text"`

        - `text: string`

          The text content.

          minLength: 1

      - `BetaManagedAgentsImageBlock object`

        Image content specified directly as base64 data or as a reference via a URL.

        - `type: "image"`

        - `source: BetaManagedAgentsBase64ImageSource or BetaManagedAgentsURLImageSource or BetaManagedAgentsFileImageSource`

          The source of the image data.

          - `BetaManagedAgentsBase64ImageSource object`

            Base64-encoded image data.

            - `type: "base64"`

            - `data: string`

              Base64-encoded image data.

              minLength: 1

            - `media_type: string`

              MIME type of the image (e.g., "image/png", "image/jpeg", "image/gif", "image/webp").

              minLength: 1

          - `BetaManagedAgentsURLImageSource object`

            Image referenced by URL.

            - `type: "url"`

            - `url: string`

              URL of the image to fetch.

              minLength: 1

          - `BetaManagedAgentsFileImageSource object`

            Image referenced by file ID.

            - `type: "file"`

            - `file_id: string`

              ID of a previously uploaded file.

              minLength: 1

      - `BetaManagedAgentsDocumentBlock object`

        Document content, either specified directly as base64 data, as text, or as a reference via a URL.

        - `type: "document"`

        - `source: BetaManagedAgentsBase64DocumentSource or BetaManagedAgentsPlainTextDocumentSource or BetaManagedAgentsURLDocumentSource or BetaManagedAgentsFileDocumentSource`

          The source of the document data.

          - `BetaManagedAgentsBase64DocumentSource object`

            Base64-encoded document data.

            - `type: "base64"`

            - `data: string`

              Base64-encoded document data.

              minLength: 1

            - `media_type: string`

              MIME type of the document (e.g., "application/pdf").

              minLength: 1

          - `BetaManagedAgentsPlainTextDocumentSource object`

            Plain text document content.

            - `type: "text"`

            - `data: string`

              The plain text content.

              minLength: 1

            - `media_type: "text/plain"`

              MIME type of the text content. Must be "text/plain".

          - `BetaManagedAgentsURLDocumentSource object`

            Document referenced by URL.

            - `type: "url"`

            - `url: string`

              URL of the document to fetch.

              minLength: 1

          - `BetaManagedAgentsFileDocumentSource object`

            Document referenced by file ID.

            - `type: "file"`

            - `file_id: string`

              ID of a previously uploaded file.

              minLength: 1

        - `context: optional string or null`

          Additional context about the document for the model.

        - `title: optional string or null`

          The title of the document.

      - `BetaManagedAgentsRedactedBlock object`

        Placeholder for content withheld by Anthropic model policy.

        - `type: "redacted"`

    - `sent_by: BetaManagedAgentsCallerIdentity or null`

      The caller that sent this event. Null when no sender was recorded.

      - `BetaManagedAgentsPersonActor object`

        A person who signed in through an identity provider.

        - `type: "person_actor"`

        - `issuer: string`

          The person's identity provider.

          maxLength: 512

        - `subject: string`

          The person's subject at that identity provider.

          maxLength: 1024

      - `BetaManagedAgentsRoleActor object`

        An IAM role.

        - `type: "role_actor"`

        - `arn: string`

          The IAM role's ARN.

          maxLength: 768

        - `role_id: string`

          The IAM role's unique ID.

          maxLength: 128

      - `BetaManagedAgentsIAMUserActor object`

        An IAM user.

        - `type: "iam_user_actor"`

        - `arn: string`

          The IAM user's ARN at the time of the request. Renaming the user changes its ARN and not its ID.

          maxLength: 768

        - `iam_user_id: string`

          The IAM user's unique ID.

          maxLength: 128

      - `BetaManagedAgentsRootUserActor object`

        The root user of an AWS account.

        - `type: "root_user_actor"`

        - `arn: string`

          The root user's ARN.

          maxLength: 768

    - `processed_at: optional string`

      Timestamp when the agent finished processing this message. Omitted while the event is queued.

      format: date-time

  - `BetaManagedAgentsBedrockUserInterruptEvent object`

    An interrupt event that pauses agent execution and returns control to the user.

    - `type: "user.interrupt"`

    - `id: string`

      Unique identifier for this event.

      pattern: ^sevt_(local_)?01[1-9A-HJ-NP-Za-km-z]{22}$

    - `sent_by: BetaManagedAgentsCallerIdentity or null`

      The caller that sent this event. Null when no sender was recorded.

    - `processed_at: optional string`

      Timestamp when the interrupt was processed. Omitted while the event is queued.

      format: date-time

    - `session_thread_id: optional string`

      If absent, interrupts every non-archived thread in a multiagent session (or the primary alone in a single-agent session). If present, interrupts only the named thread.

      pattern: ^sthr_(local_)?01[1-9A-HJ-NP-Za-km-z]{22}$

  - `BetaManagedAgentsBedrockUserToolConfirmationEvent object`

    A tool confirmation event that approves or denies a pending tool execution.

    - `type: "user.tool_confirmation"`

    - `id: string`

      Unique identifier for this event.

      pattern: ^sevt_(local_)?01[1-9A-HJ-NP-Za-km-z]{22}$

    - `result: "allow" or "deny"`

      The confirmation result: 'allow' or 'deny'.

      - `"allow"`

      - `"deny"`

    - `sent_by: BetaManagedAgentsCallerIdentity or null`

      The caller that sent this event. Null when no sender was recorded.

    - `tool_use_id: string`

      The id of the `agent.tool_use`, `agent.mcp_tool_use` or `agent.custom_tool_use` event this confirmation answers. That event has `evaluated_permission` `ask`. A `session.status_idle` event's `stop_reason.event_ids` field can also list the id, but that event can come much later, or never.

      pattern: ^(sevt_|toolu_)[A-Za-z0-9_-]+$

    - `deny_message: optional string`

      Message providing context for a 'deny' decision.

    - `processed_at: optional string`

      Timestamp when the confirmation was processed. Omitted while the event is queued.

      format: date-time

    - `session_thread_id: optional string`

      Set by the server to the subagent thread this confirmation was routed to. Omitted when it was routed to the primary thread.

      pattern: ^sthr_(local_)?01[1-9A-HJ-NP-Za-km-z]{22}$

  - `BetaManagedAgentsBedrockUserCustomToolResultEvent object`

    Event sent by the client providing the result of a custom tool execution.

    - `type: "user.custom_tool_result"`

    - `id: string`

      Unique identifier for this event.

      pattern: ^sevt_(local_)?01[1-9A-HJ-NP-Za-km-z]{22}$

    - `custom_tool_use_id: string`

      The id of the `agent.custom_tool_use` event this result corresponds to. A `session.status_idle` event's `stop_reason.event_ids` field can also list the id, but that event can come much later, or never.

    - `sent_by: BetaManagedAgentsCallerIdentity or null`

      The caller that sent this event. Null when no sender was recorded.

    - `content: optional array of BetaManagedAgentsTextBlock or BetaManagedAgentsImageBlock or BetaManagedAgentsDocumentBlock or BetaManagedAgentsSearchResultBlock`

      The result content returned by the tool.

      - `BetaManagedAgentsTextBlock object`

        Regular text content.

      - `BetaManagedAgentsImageBlock object`

        Image content specified directly as base64 data or as a reference via a URL.

      - `BetaManagedAgentsDocumentBlock object`

        Document content, either specified directly as base64 data, as text, or as a reference via a URL.

      - `BetaManagedAgentsSearchResultBlock object`

        A block containing a web search result.

        - `type: "search_result"`

        - `citations: BetaManagedAgentsSearchResultCitations`

          Citation settings for this search result.

          - `enabled: boolean`

            Whether citations are enabled for this search result.

        - `content: array of BetaManagedAgentsSearchResultContent`

          Array of text content blocks from the search result.

          - `type: "text"`

          - `text: string`

            The text content.

            minLength: 1

        - `source: string`

          The URL source of the search result.

          minLength: 1

        - `title: string`

          The title of the search result.

          minLength: 1

    - `is_error: optional boolean`

      Whether the tool execution resulted in an error.

    - `processed_at: optional string`

      Timestamp when this result was processed. Omitted while the event is queued.

      format: date-time

    - `session_thread_id: optional string`

      Set by the server to the subagent thread this result was routed to. Omitted when it was routed to the primary thread.

      pattern: ^sthr_(local_)?01[1-9A-HJ-NP-Za-km-z]{22}$

  - `BetaManagedAgentsBedrockUserDefineOutcomeEvent object`

    A stored `user.define_outcome` event. It holds the server-generated `outcome_id` that the `span.outcome_evaluation_*` events reference. Amazon Bedrock does not support outcomes: a request that sends this event fails with a 400 error. When the error has details, `error.details.error_code` is `feature_unsupported_on_platform`.

    - `type: "user.define_outcome"`

    - `id: string`

      Unique identifier for this event.

      pattern: ^sevt_(local_)?01[1-9A-HJ-NP-Za-km-z]{22}$

    - `description: string`

      What the agent should produce. Copied from the input event.

    - `max_iterations: number or null`

      Evaluate-then-revise cycles before giving up. Null when the input event set none.

      format: int32

    - `outcome_id: string`

      Server-generated `outc_` ID for this outcome. Referenced by `span.outcome_evaluation_*` events and the session's `outcome_evaluations` list.

      pattern: ^outc_(local_)?01[1-9A-HJ-NP-Za-km-z]{22}$

    - `processed_at: string`

      The arrival time while the outcome waits, then the time the server processed the event.

      format: date-time

    - `rubric: BetaManagedAgentsFileRubric or BetaManagedAgentsTextRubric`

      How to grade the outcome.

      - `BetaManagedAgentsFileRubric object`

        Rubric referenced by a file uploaded via the Files API.

        - `type: "file"`

        - `file_id: string`

          ID of the rubric file.

      - `BetaManagedAgentsTextRubric object`

        Rubric content provided inline as text.

        - `type: "text"`

        - `content: string`

          Rubric content. Plain text or markdown — the grader treats it as freeform text.

    - `sent_by: BetaManagedAgentsCallerIdentity or null`

      The caller that sent this event. Null when no sender was recorded.

  - `BetaManagedAgentsUserToolResultEvent object`

    Event sent by the client providing the result of an agent-toolset tool execution. Only valid on `self_hosted` environments, where sandbox-routed tools are executed by the client rather than the server.

    - `type: "user.tool_result"`

    - `id: string`

      Unique identifier for this event.

    - `tool_use_id: string`

      The id of the `agent.tool_use` event this result corresponds to, which can be found in the last `session.status_idle` [event's](https://platform.claude.com/docs/en/api/beta/sessions/events/list?sdk=http#beta_managed_agents_session_requires_action.event_ids) `stop_reason.event_ids` field. If the session has `async_tools` enabled, the session may never enter the idle state, so watch for `agent.tool_use` events and not session status. Run a call only if its `evaluated_permission` is `allow`, or after a `user.tool_confirmation` allows it.

    - `content: optional array of BetaManagedAgentsTextBlock or BetaManagedAgentsImageBlock or BetaManagedAgentsDocumentBlock or BetaManagedAgentsSearchResultBlock`

      The result content returned by the tool.

      - `BetaManagedAgentsTextBlock object`

        Regular text content.

      - `BetaManagedAgentsImageBlock object`

        Image content specified directly as base64 data or as a reference via a URL.

      - `BetaManagedAgentsDocumentBlock object`

        Document content, either specified directly as base64 data, as text, or as a reference via a URL.

      - `BetaManagedAgentsSearchResultBlock object`

        A block containing a web search result.

    - `is_error: optional boolean or null`

      Whether the tool execution resulted in an error.

    - `processed_at: optional string or null`

      Timestamp when this result was processed.

      format: date-time

    - `session_thread_id: optional string or null`

      Set by the server to the subagent thread this result was routed to. Omitted when it was routed to the primary thread.

  - `BetaManagedAgentsBedrockSystemMessageEvent object`

    A mid-conversation system message event. Carries system-role content that is appended to the session as a `role: "system"` turn.

    - `type: "system.message"`

    - `id: string`

      Unique identifier for this event.

      pattern: ^sevt_(local_)?01[1-9A-HJ-NP-Za-km-z]{22}$

    - `content: array of BetaManagedAgentsSystemContentBlock`

      System content blocks. Text-only.

      - `type: "text"`

      - `text: string`

        The text content.

        minLength: 1

    - `sent_by: BetaManagedAgentsCallerIdentity or null`

      The caller that sent this event. Null when no sender was recorded.

    - `processed_at: optional string`

      Timestamp when this system message was processed. Omitted while the event is queued.

      format: date-time

  - `BetaManagedAgentsAgentCustomToolUseEvent object`

    Event emitted when the agent calls a custom tool. When `evaluated_permission` is present, act on it as soon as this event arrives, without waiting for `session.status_idle`: on `allow`, run the tool and send `user.custom_tool_result`; on `ask`, send `user.tool_confirmation`; on `deny`, do not run the tool. The session stays `running` while it has other work to do, so an idle event for this call can come much later, or never. When `evaluated_permission` is absent, no decision is shown and the server may have refused the call: run it only once a `session.status_idle` lists its id in `stop_reason.event_ids`, even if that takes a long time or never happens. In either case, the server can close a call before the client answers it, for example at an interrupt: a result for this event's id that the client did not send then appears on the thread that made the call. The call is then over: do not start the tool, stop it if it is running, and send nothing more for this id.

    - `type: "agent.custom_tool_use"`

    - `id: string`

      Unique identifier for this event.

    - `input: map[unknown]`

      Input parameters for the tool call.

    - `name: string`

      Name of the custom tool being called.

    - `processed_at: string`

      Timestamp when this tool use was processed.

      format: date-time

    - `evaluated_permission: optional BetaManagedAgentsAgentEvaluatedPermission`

      The server's permission decision for this call. allow: the call waits for the client to run the tool and send `user.custom_tool_result`. ask: the call waits for a `user.tool_confirmation` naming this event's id; if the client allows the call, it then runs the tool and sends `user.custom_tool_result` for the same id, and no new `agent.custom_tool_use` event comes for it. deny: the call is not for the client to run; the server closes it with an error result itself, and any result the client sends for this id has no effect. Can be absent, for example on events recorded before custom tools carried a permission policy. An absent value is not a decision, and the server may have refused the call: run such a call only once a `session.status_idle` lists its id in `stop_reason.event_ids`. If `evaluated_permission` is present, do not wait for an idle event.

      - `"allow"`

      - `"ask"`

      - `"deny"`

    - `evaluation: optional BetaManagedAgentsAgentToolEvaluation`

      Which resolved permission_policy produced evaluated_permission: always_allow, always_ask, or auto (with the server's per-invocation judgement). Absent when evaluated_permission is absent, and when the server refused the call before any policy applied (for example, the tool was removed from the session); such a refusal has evaluated_permission deny.

      - `BetaManagedAgentsAgentToolEvaluationAlwaysAllow object`

        The resolved permission_policy was always_allow; accompanies evaluated_permission "allow".

        - `type: "always_allow"`

      - `BetaManagedAgentsAgentToolEvaluationAlwaysAsk object`

        The resolved permission_policy was always_ask; accompanies evaluated_permission "ask".

        - `type: "always_ask"`

      - `BetaManagedAgentsAgentToolEvaluationAuto object`

        The resolved permission_policy was auto: the server judged this invocation individually.

        - `type: "auto"`

        - `evaluated_permission: BetaManagedAgentsAgentAutoEvaluatedPermission`

          The server's judgement for this invocation.

          - `BetaManagedAgentsAgentAutoEvaluatedPermissionAllow object`

            The server judged the invocation safe to execute without client approval.

            - `type: "allow"`

          - `BetaManagedAgentsAgentAutoEvaluatedPermissionAsk object`

            The server reached no judgement; the invocation is held for client approval.

            - `type: "ask"`

            - `reason_code: string`

              The judgement's grounds in registry-bound terms, for client branching and audit rather than end-user display. Open registry; currently "indeterminate" (no judgement was reached). Clients must tolerate values outside this set.

              maxLength: 64

          - `BetaManagedAgentsAgentAutoEvaluatedPermissionDeny object`

            The server judged the invocation high-risk, or reached no judgement and did not hold it for client approval (for example, because the organization is out of credits or has reached a spend limit): it is not executed, and an error tool result is appended in its place.

            - `type: "deny"`

            - `reason_code: string`

              The judgement's grounds in registry-bound terms. Open registry; currently "high_risk" (judged high-risk; the call does not run) and "indeterminate" (no judgement was reached; the call does not run). Clients must tolerate values outside this set.

              maxLength: 64

    - `session_thread_id: optional string or null`

      When set, this event was cross-posted from a subagent's thread to surface its custom tool use on the primary thread's stream. Empty on the thread's own events. Informational only: the server routes the matching `user.custom_tool_result` by `custom_tool_use_id`, so clients do not send it back.

  - `BetaManagedAgentsAgentMessageEvent object`

    An agent response event in the session conversation.

    - `type: "agent.message"`

    - `id: string`

      Unique identifier for this event.

    - `content: array of BetaManagedAgentsTextBlock or BetaManagedAgentsRedactedBlock`

      Array of text blocks comprising the agent response.

      - `BetaManagedAgentsTextBlock object`

        Regular text content.

      - `BetaManagedAgentsRedactedBlock object`

        Placeholder for content withheld by Anthropic model policy.

    - `processed_at: string`

      Timestamp when this response was generated.

      format: date-time

  - `BetaManagedAgentsAgentThinkingEvent object`

    Indicates the agent is making forward progress via extended thinking. A progress signal, not a content carrier.

    - `type: "agent.thinking"`

    - `id: string`

      Unique identifier for this event.

    - `processed_at: string`

      Timestamp when this thinking was produced.

      format: date-time

  - `BetaManagedAgentsAgentMCPToolUseEvent object`

    Event emitted when the agent invokes a tool provided by an MCP server.

    - `type: "agent.mcp_tool_use"`

    - `id: string`

      Unique identifier for this event.

    - `input: map[unknown]`

      Input parameters for the tool call.

    - `mcp_server_name: string`

      Name of the MCP server providing the tool.

    - `name: string`

      Name of the MCP tool being used.

    - `processed_at: string`

      Timestamp when this event was processed.

      format: date-time

    - `evaluated_permission: optional BetaManagedAgentsAgentEvaluatedPermission`

      The evaluated permission policy for this tool invocation.

    - `evaluation: optional BetaManagedAgentsAgentToolEvaluation`

      Which resolved permission_policy produced evaluated_permission: always_allow, always_ask, or auto (with the server's per-invocation judgement). Absent only when the server refused the call before any policy applied (for example, the named tool is not enabled in the session); such a refusal has evaluated_permission deny. An event recorded before this field existed reads as the arm its evaluated_permission implies (always_allow for allow, always_ask for ask).

    - `session_thread_id: optional string or null`

      When set, this event was cross-posted from a subagent's thread to surface its permission request on the primary thread's stream. Empty on the thread's own events. Informational only: the server routes the matching `user.tool_confirmation` by `tool_use_id`, so clients do not send it back.

  - `BetaManagedAgentsBedrockAgentMCPToolResultEvent object`

    Event representing the result of an MCP tool execution.

    - `type: "agent.mcp_tool_result"`

    - `id: string`

      Unique identifier for this event.

      pattern: ^sevt_(local_)?01[1-9A-HJ-NP-Za-km-z]{22}$

    - `content: array of BetaManagedAgentsTextBlock or BetaManagedAgentsImageBlock or BetaManagedAgentsDocumentBlock or BetaManagedAgentsSearchResultBlock`

      The result content returned by the tool.

      - `BetaManagedAgentsTextBlock object`

        Regular text content.

      - `BetaManagedAgentsImageBlock object`

        Image content specified directly as base64 data or as a reference via a URL.

      - `BetaManagedAgentsDocumentBlock object`

        Document content, either specified directly as base64 data, as text, or as a reference via a URL.

      - `BetaManagedAgentsSearchResultBlock object`

        A block containing a web search result.

    - `is_error: boolean`

      Whether the tool execution resulted in an error.

    - `mcp_tool_use_id: string`

      The id of the `agent.mcp_tool_use` event this result corresponds to.

      pattern: ^sevt_(local_)?01[1-9A-HJ-NP-Za-km-z]{22}$

    - `processed_at: string or null`

      Timestamp when this event was processed. Null while the result is queued.

      format: date-time

  - `BetaManagedAgentsAgentToolUseEvent object`

    Event emitted when the agent invokes a built-in agent tool.

    - `type: "agent.tool_use"`

    - `id: string`

      Unique identifier for this event.

    - `input: map[unknown]`

      Input parameters for the tool call.

    - `name: string`

      Name of the agent tool being used.

    - `processed_at: string`

      Timestamp when this event was processed.

      format: date-time

    - `evaluated_permission: optional BetaManagedAgentsAgentEvaluatedPermission`

      The evaluated permission policy for this tool invocation.

    - `evaluation: optional BetaManagedAgentsAgentToolEvaluation`

      Which resolved permission_policy produced evaluated_permission: always_allow, always_ask, or auto (with the server's per-invocation judgement). Absent only when the server refused the call before any policy applied (for example, the named tool is not enabled in the session); such a refusal has evaluated_permission deny. An event recorded before this field existed reads as the arm its evaluated_permission implies (always_allow for allow, always_ask for ask).

    - `session_thread_id: optional string or null`

      When set, this event was cross-posted from a subagent's thread to surface its permission request on the primary thread's stream. Empty on the thread's own events. Informational only: the server routes the matching `user.tool_confirmation` or `user.tool_result` by `tool_use_id`, so clients do not send it back.

  - `BetaManagedAgentsBedrockAgentToolResultEvent object`

    The result of a tool call that the service ran or ended itself, such as a memory tool call, or a built-in tool call that was interrupted or denied. A call that goes to the sandbox normally gets a `user.tool_result` event instead, even when the sandbox does not start or stops answering. Clients cannot send either event.

    - `type: "agent.tool_result"`

    - `id: string`

      Unique identifier for this event.

      pattern: ^sevt_(local_)?01[1-9A-HJ-NP-Za-km-z]{22}$

    - `content: array of BetaManagedAgentsTextBlock or BetaManagedAgentsImageBlock or BetaManagedAgentsDocumentBlock or BetaManagedAgentsSearchResultBlock`

      The result content returned by the tool.

      - `BetaManagedAgentsTextBlock object`

        Regular text content.

      - `BetaManagedAgentsImageBlock object`

        Image content specified directly as base64 data or as a reference via a URL.

      - `BetaManagedAgentsDocumentBlock object`

        Document content, either specified directly as base64 data, as text, or as a reference via a URL.

      - `BetaManagedAgentsSearchResultBlock object`

        A block containing a web search result.

    - `is_error: boolean`

      Whether the tool execution resulted in an error.

    - `processed_at: string or null`

      Timestamp when this event was processed. Null while the result is queued.

      format: date-time

    - `tool_use_id: string`

      The id of the `agent.tool_use` event this result corresponds to.

      pattern: ^sevt_(local_)?01[1-9A-HJ-NP-Za-km-z]{22}$

  - `BetaManagedAgentsAgentThreadMessageReceivedEvent object`

    Delivery event written to the target thread's input stream when an agent-to-agent message arrives.

    - `type: "agent.thread_message_received"`

    - `id: string`

      Unique identifier for this event.

    - `content: array of BetaManagedAgentsTextBlock or BetaManagedAgentsImageBlock or BetaManagedAgentsDocumentBlock or BetaManagedAgentsRedactedBlock`

      Message content blocks.

      - `BetaManagedAgentsTextBlock object`

        Regular text content.

      - `BetaManagedAgentsImageBlock object`

        Image content specified directly as base64 data or as a reference via a URL.

      - `BetaManagedAgentsDocumentBlock object`

        Document content, either specified directly as base64 data, as text, or as a reference via a URL.

      - `BetaManagedAgentsRedactedBlock object`

        Placeholder for content withheld by Anthropic model policy.

    - `from_session_thread_id: string`

      Public `sthr_` ID of the thread that sent the message.

    - `processed_at: string`

      Timestamp when the message was received.

      format: date-time

    - `from_agent_name: optional string or null`

      Name of the callable agent this message came from. Absent when received from the primary agent.

  - `BetaManagedAgentsAgentThreadMessageSentEvent object`

    Observability event emitted to the sender's output stream when an agent-to-agent message is sent.

    - `type: "agent.thread_message_sent"`

    - `id: string`

      Unique identifier for this event.

    - `content: array of BetaManagedAgentsTextBlock or BetaManagedAgentsImageBlock or BetaManagedAgentsDocumentBlock or BetaManagedAgentsRedactedBlock`

      Message content blocks.

      - `BetaManagedAgentsTextBlock object`

        Regular text content.

      - `BetaManagedAgentsImageBlock object`

        Image content specified directly as base64 data or as a reference via a URL.

      - `BetaManagedAgentsDocumentBlock object`

        Document content, either specified directly as base64 data, as text, or as a reference via a URL.

      - `BetaManagedAgentsRedactedBlock object`

        Placeholder for content withheld by Anthropic model policy.

    - `processed_at: string`

      Timestamp when the message was sent.

      format: date-time

    - `to_session_thread_id: string`

      Public `sthr_` ID of the thread the message was sent to.

    - `to_agent_name: optional string or null`

      Name of the callable agent this message was sent to. Absent when sent to the primary agent.

  - `BetaManagedAgentsAgentThreadContextCompactedEvent object`

    Indicates that context compaction (summarization) occurred during the session.

    - `type: "agent.thread_context_compacted"`

    - `id: string`

      Unique identifier for this event.

    - `processed_at: string`

      Timestamp when compaction was processed.

      format: date-time

  - `BetaManagedAgentsBedrockSessionErrorEvent object`

    An error event indicating a problem occurred during session execution.

    - `type: "session.error"`

    - `id: string`

      Unique identifier for this event.

      pattern: ^sevt_(local_)?01[1-9A-HJ-NP-Za-km-z]{22}$

    - `error: BetaManagedAgentsUnknownErrorObject or BetaManagedAgentsModelOverloadedErrorObject or BetaManagedAgentsModelRateLimitedErrorObject or 11 more`

      - `BetaManagedAgentsUnknownErrorObject object`

        An unknown or unexpected error occurred during session execution. A fallback variant; clients that don't recognize a new error code can match on `retry_status` and `message` alone.

        - `type: "unknown_error"`

        - `message: string`

          Human-readable error description.

        - `retry_status: BetaManagedAgentsRetryStatusRetrying or BetaManagedAgentsRetryStatusExhausted or BetaManagedAgentsRetryStatusTerminal`

          What the client should do next.

          - `BetaManagedAgentsRetryStatusRetrying object`

            The server is retrying automatically. Client should wait; the same error type may fire again as retrying, then once as exhausted when the retry budget runs out.

            - `type: "retrying"`

          - `BetaManagedAgentsRetryStatusExhausted object`

            This turn is dead and the session returns to idle. Client may send a new prompt. User messages that the agent has not yet read stay queued for a later turn. If the session has `async_tools` enabled, it can stay `running` with no time limit. The client can send a new prompt before it goes idle, which can end open tool calls. It can also go idle with `requires_action` if a tool call still waits on the client.

            - `type: "exhausted"`

          - `BetaManagedAgentsRetryStatusTerminal object`

            The session encountered a terminal error and will transition to `terminated` state.

            - `type: "terminal"`

      - `BetaManagedAgentsModelOverloadedErrorObject object`

        The model is currently overloaded. Emitted after automatic retries are exhausted.

        - `type: "model_overloaded_error"`

        - `message: string`

          Human-readable error description.

        - `retry_status: BetaManagedAgentsRetryStatusRetrying or BetaManagedAgentsRetryStatusExhausted or BetaManagedAgentsRetryStatusTerminal`

          What the client should do next.

          - `BetaManagedAgentsRetryStatusRetrying object`

            The server is retrying automatically. Client should wait; the same error type may fire again as retrying, then once as exhausted when the retry budget runs out.

          - `BetaManagedAgentsRetryStatusExhausted object`

            This turn is dead and the session returns to idle. Client may send a new prompt. User messages that the agent has not yet read stay queued for a later turn. If the session has `async_tools` enabled, it can stay `running` with no time limit. The client can send a new prompt before it goes idle, which can end open tool calls. It can also go idle with `requires_action` if a tool call still waits on the client.

          - `BetaManagedAgentsRetryStatusTerminal object`

            The session encountered a terminal error and will transition to `terminated` state.

      - `BetaManagedAgentsModelRateLimitedErrorObject object`

        The model request was rate-limited.

        - `type: "model_rate_limited_error"`

        - `message: string`

          Human-readable error description.

        - `retry_status: BetaManagedAgentsRetryStatusRetrying or BetaManagedAgentsRetryStatusExhausted or BetaManagedAgentsRetryStatusTerminal`

          What the client should do next.

          - `BetaManagedAgentsRetryStatusRetrying object`

            The server is retrying automatically. Client should wait; the same error type may fire again as retrying, then once as exhausted when the retry budget runs out.

          - `BetaManagedAgentsRetryStatusExhausted object`

            This turn is dead and the session returns to idle. Client may send a new prompt. User messages that the agent has not yet read stay queued for a later turn. If the session has `async_tools` enabled, it can stay `running` with no time limit. The client can send a new prompt before it goes idle, which can end open tool calls. It can also go idle with `requires_action` if a tool call still waits on the client.

          - `BetaManagedAgentsRetryStatusTerminal object`

            The session encountered a terminal error and will transition to `terminated` state.

      - `BetaManagedAgentsModelRequestFailedErrorObject object`

        A model request failed for a reason other than overload or rate-limiting.

        - `type: "model_request_failed_error"`

        - `message: string`

          Human-readable error description.

        - `retry_status: BetaManagedAgentsRetryStatusRetrying or BetaManagedAgentsRetryStatusExhausted or BetaManagedAgentsRetryStatusTerminal`

          What the client should do next.

          - `BetaManagedAgentsRetryStatusRetrying object`

            The server is retrying automatically. Client should wait; the same error type may fire again as retrying, then once as exhausted when the retry budget runs out.

          - `BetaManagedAgentsRetryStatusExhausted object`

            This turn is dead and the session returns to idle. Client may send a new prompt. User messages that the agent has not yet read stay queued for a later turn. If the session has `async_tools` enabled, it can stay `running` with no time limit. The client can send a new prompt before it goes idle, which can end open tool calls. It can also go idle with `requires_action` if a tool call still waits on the client.

          - `BetaManagedAgentsRetryStatusTerminal object`

            The session encountered a terminal error and will transition to `terminated` state.

      - `BetaManagedAgentsMCPConnectionFailedErrorObject object`

        Failed to connect to an MCP server.

        - `type: "mcp_connection_failed_error"`

        - `mcp_server_name: string`

          Name of the MCP server that failed to connect.

        - `message: string`

          Human-readable error description.

        - `retry_status: BetaManagedAgentsRetryStatusRetrying or BetaManagedAgentsRetryStatusExhausted or BetaManagedAgentsRetryStatusTerminal`

          What the client should do next.

          - `BetaManagedAgentsRetryStatusRetrying object`

            The server is retrying automatically. Client should wait; the same error type may fire again as retrying, then once as exhausted when the retry budget runs out.

          - `BetaManagedAgentsRetryStatusExhausted object`

            This turn is dead and the session returns to idle. Client may send a new prompt. User messages that the agent has not yet read stay queued for a later turn. If the session has `async_tools` enabled, it can stay `running` with no time limit. The client can send a new prompt before it goes idle, which can end open tool calls. It can also go idle with `requires_action` if a tool call still waits on the client.

          - `BetaManagedAgentsRetryStatusTerminal object`

            The session encountered a terminal error and will transition to `terminated` state.

      - `BetaManagedAgentsMCPAuthenticationFailedErrorObject object`

        Authentication to an MCP server failed.

        - `type: "mcp_authentication_failed_error"`

        - `mcp_server_name: string`

          Name of the MCP server that failed authentication.

        - `message: string`

          Human-readable error description.

        - `retry_status: BetaManagedAgentsRetryStatusRetrying or BetaManagedAgentsRetryStatusExhausted or BetaManagedAgentsRetryStatusTerminal`

          What the client should do next.

          - `BetaManagedAgentsRetryStatusRetrying object`

            The server is retrying automatically. Client should wait; the same error type may fire again as retrying, then once as exhausted when the retry budget runs out.

          - `BetaManagedAgentsRetryStatusExhausted object`

            This turn is dead and the session returns to idle. Client may send a new prompt. User messages that the agent has not yet read stay queued for a later turn. If the session has `async_tools` enabled, it can stay `running` with no time limit. The client can send a new prompt before it goes idle, which can end open tool calls. It can also go idle with `requires_action` if a tool call still waits on the client.

          - `BetaManagedAgentsRetryStatusTerminal object`

            The session encountered a terminal error and will transition to `terminated` state.

      - `BetaManagedAgentsToolUseLimitReachedErrorObject object`

        The turn stopped at one of two limits on tool use, not because a request failed. One limit is on tool-use rounds (one model response that calls tools, plus running those tools, is one round). The other is on model responses in a row that each request a single tool call and are cut off by the model's output or context limit before the call is complete. None of those calls runs. `message` states the limit that applied. The thread goes idle with `stop_reason: retries_exhausted` (a child thread then terminates); the next `user.message` starts a new turn. If the session has `async_tools` enabled, the thread can stay `running` first. It can also go idle with `requires_action`, without terminating, if a tool call still waits on the client.

        - `type: "tool_use_limit_reached_error"`

        - `message: string`

          Human-readable error description.

        - `retry_status: BetaManagedAgentsRetryStatusRetrying or BetaManagedAgentsRetryStatusExhausted or BetaManagedAgentsRetryStatusTerminal`

          What the client should do next.

          - `BetaManagedAgentsRetryStatusRetrying object`

            The server is retrying automatically. Client should wait; the same error type may fire again as retrying, then once as exhausted when the retry budget runs out.

          - `BetaManagedAgentsRetryStatusExhausted object`

            This turn is dead and the session returns to idle. Client may send a new prompt. User messages that the agent has not yet read stay queued for a later turn. If the session has `async_tools` enabled, it can stay `running` with no time limit. The client can send a new prompt before it goes idle, which can end open tool calls. It can also go idle with `requires_action` if a tool call still waits on the client.

          - `BetaManagedAgentsRetryStatusTerminal object`

            The session encountered a terminal error and will transition to `terminated` state.

      - `BetaManagedAgentsCompactionLimitReachedErrorObject object`

        The turn stopped because the context was compacted the maximum number of times in a row without the model producing a message or a tool call, not because a request failed. The thread goes idle with `stop_reason: retries_exhausted` (a child thread then terminates); the next `user.message` starts a new turn. If the session has `async_tools` enabled, the thread can stay `running` first. It can also go idle with `requires_action`, without terminating, if a tool call still waits on the client.

        - `type: "compaction_limit_reached_error"`

        - `message: string`

          Human-readable error description.

        - `retry_status: BetaManagedAgentsRetryStatusRetrying or BetaManagedAgentsRetryStatusExhausted or BetaManagedAgentsRetryStatusTerminal`

          What the client should do next.

          - `BetaManagedAgentsRetryStatusRetrying object`

            The server is retrying automatically. Client should wait; the same error type may fire again as retrying, then once as exhausted when the retry budget runs out.

          - `BetaManagedAgentsRetryStatusExhausted object`

            This turn is dead and the session returns to idle. Client may send a new prompt. User messages that the agent has not yet read stay queued for a later turn. If the session has `async_tools` enabled, it can stay `running` with no time limit. The client can send a new prompt before it goes idle, which can end open tool calls. It can also go idle with `requires_action` if a tool call still waits on the client.

          - `BetaManagedAgentsRetryStatusTerminal object`

            The session encountered a terminal error and will transition to `terminated` state.

      - `BetaManagedAgentsS3AccessDeniedErrorObject object`

        S3 refused the sandbox's execution role, or the bucket does not belong to the account that created the session. No tool runs in the sandbox until it starts successfully.

        - `type: "s3_access_denied_error"`

        - `message: string`

          Human-readable error description.

        - `path: string or null`

          The `mount_path` of the entry that failed. Null when it could not be identified.

        - `retry_status: BetaManagedAgentsRetryStatusRetrying or BetaManagedAgentsRetryStatusExhausted or BetaManagedAgentsRetryStatusTerminal`

          What the client should do next. Always `exhausted`. Fix the cause before trying again. This error can end a running turn with the stop reason `retries_exhausted`. To retry, send a new message, which tries the mounts and copies again. Messages the session already accepted are kept, so do not send them again. If the session is already idle, it keeps its stop reason, and no `session.status_idle` event follows.

          - `BetaManagedAgentsRetryStatusRetrying object`

            The server is retrying automatically. Client should wait; the same error type may fire again as retrying, then once as exhausted when the retry budget runs out.

          - `BetaManagedAgentsRetryStatusExhausted object`

            This turn is dead and the session returns to idle. Client may send a new prompt. User messages that the agent has not yet read stay queued for a later turn. If the session has `async_tools` enabled, it can stay `running` with no time limit. The client can send a new prompt before it goes idle, which can end open tool calls. It can also go idle with `requires_action` if a tool call still waits on the client.

          - `BetaManagedAgentsRetryStatusTerminal object`

            The session encountered a terminal error and will transition to `terminated` state.

      - `BetaManagedAgentsS3NotFoundErrorObject object`

        The bucket of a mount, or the object of a copy, does not exist. No tool runs in the sandbox until it starts successfully.

        - `type: "s3_not_found_error"`

        - `message: string`

          Human-readable error description.

        - `path: string or null`

          The `mount_path` of the entry that failed. Null when it could not be identified.

        - `retry_status: BetaManagedAgentsRetryStatusRetrying or BetaManagedAgentsRetryStatusExhausted or BetaManagedAgentsRetryStatusTerminal`

          What the client should do next. Always `exhausted`. Fix the cause before trying again. This error can end a running turn with the stop reason `retries_exhausted`. To retry, send a new message, which tries the mounts and copies again. Messages the session already accepted are kept, so do not send them again. If the session is already idle, it keeps its stop reason, and no `session.status_idle` event follows.

          - `BetaManagedAgentsRetryStatusRetrying object`

            The server is retrying automatically. Client should wait; the same error type may fire again as retrying, then once as exhausted when the retry budget runs out.

          - `BetaManagedAgentsRetryStatusExhausted object`

            This turn is dead and the session returns to idle. Client may send a new prompt. User messages that the agent has not yet read stay queued for a later turn. If the session has `async_tools` enabled, it can stay `running` with no time limit. The client can send a new prompt before it goes idle, which can end open tool calls. It can also go idle with `requires_action` if a tool call still waits on the client.

          - `BetaManagedAgentsRetryStatusTerminal object`

            The session encountered a terminal error and will transition to `terminated` state.

      - `BetaManagedAgentsS3MountErrorObject object`

        A mount failed, and no more specific error type describes the cause. It can also be sent, with a null `path`, when the sandbox is not ready in time. No tool runs in the sandbox until it starts successfully.

        - `type: "s3_mount_error"`

        - `message: string`

          Human-readable error description.

        - `path: string or null`

          The `mount_path` of the entry that failed. Null when it could not be identified.

        - `retry_status: BetaManagedAgentsRetryStatusRetrying or BetaManagedAgentsRetryStatusExhausted or BetaManagedAgentsRetryStatusTerminal`

          What the client should do next. Always `exhausted`. Fix the cause, if there is one, before trying again. This error can end a running turn with the stop reason `retries_exhausted`. To retry, send a new message, which tries the mounts and copies again. Messages the session already accepted are kept, so do not send them again. If the session is already idle, it keeps its stop reason, and no `session.status_idle` event follows. If the sandbox stopped while a tool call was running and the retry fails too, create a new session.

          - `BetaManagedAgentsRetryStatusRetrying object`

            The server is retrying automatically. Client should wait; the same error type may fire again as retrying, then once as exhausted when the retry budget runs out.

          - `BetaManagedAgentsRetryStatusExhausted object`

            This turn is dead and the session returns to idle. Client may send a new prompt. User messages that the agent has not yet read stay queued for a later turn. If the session has `async_tools` enabled, it can stay `running` with no time limit. The client can send a new prompt before it goes idle, which can end open tool calls. It can also go idle with `requires_action` if a tool call still waits on the client.

          - `BetaManagedAgentsRetryStatusTerminal object`

            The session encountered a terminal error and will transition to `terminated` state.

      - `BetaManagedAgentsS3CopyErrorObject object`

        A copy failed, and no more specific error type describes the cause. An object over the `s3_object` size limits is one such cause. No tool runs in the sandbox until it starts successfully.

        - `type: "s3_copy_error"`

        - `message: string`

          Human-readable error description.

        - `path: string or null`

          The `mount_path` of the entry that failed. Null when it could not be identified.

        - `retry_status: BetaManagedAgentsRetryStatusRetrying or BetaManagedAgentsRetryStatusExhausted or BetaManagedAgentsRetryStatusTerminal`

          What the client should do next. Always `exhausted`. Fix the cause before trying again. This error can end a running turn with the stop reason `retries_exhausted`. To retry, send a new message, which tries the mounts and copies again. Messages the session already accepted are kept, so do not send them again. If the session is already idle, it keeps its stop reason, and no `session.status_idle` event follows.

          - `BetaManagedAgentsRetryStatusRetrying object`

            The server is retrying automatically. Client should wait; the same error type may fire again as retrying, then once as exhausted when the retry budget runs out.

          - `BetaManagedAgentsRetryStatusExhausted object`

            This turn is dead and the session returns to idle. Client may send a new prompt. User messages that the agent has not yet read stay queued for a later turn. If the session has `async_tools` enabled, it can stay `running` with no time limit. The client can send a new prompt before it goes idle, which can end open tool calls. It can also go idle with `requires_action` if a tool call still waits on the client.

          - `BetaManagedAgentsRetryStatusTerminal object`

            The session encountered a terminal error and will transition to `terminated` state.

      - `BetaManagedAgentsMountPathConflictErrorObject object`

        The `mount_path` of an `s3_mount` or `s3_object` is at, above, or under a mount the sandbox already holds. An `s3_object` under storage kept for this session alone, such as AgentCore session storage, is not a conflict. A retry cannot clear the conflict: create a new session with another path, or change the sandbox.

        - `type: "mount_path_conflict_error"`

        - `message: string`

          Human-readable error description.

        - `path: string or null`

          The `mount_path` of the entry that failed. Null when it could not be identified.

        - `retry_status: BetaManagedAgentsRetryStatusRetrying or BetaManagedAgentsRetryStatusExhausted or BetaManagedAgentsRetryStatusTerminal`

          What the client should do next. Always `exhausted`. Create a new session with another path, or change the sandbox. This error can end a running turn with the stop reason `retries_exhausted`. If the session is already idle, it keeps its stop reason, and no `session.status_idle` event follows.

          - `BetaManagedAgentsRetryStatusRetrying object`

            The server is retrying automatically. Client should wait; the same error type may fire again as retrying, then once as exhausted when the retry budget runs out.

          - `BetaManagedAgentsRetryStatusExhausted object`

            This turn is dead and the session returns to idle. Client may send a new prompt. User messages that the agent has not yet read stay queued for a later turn. If the session has `async_tools` enabled, it can stay `running` with no time limit. The client can send a new prompt before it goes idle, which can end open tool calls. It can also go idle with `requires_action` if a tool call still waits on the client.

          - `BetaManagedAgentsRetryStatusTerminal object`

            The session encountered a terminal error and will transition to `terminated` state.

      - `BetaManagedAgentsWorkingDirectoryErrorObject object`

        `working_directory` does not exist, and the user the session's tools run as may not create it. A retry cannot clear it: create a new session with another path, or change the sandbox.

        - `type: "working_directory_error"`

        - `message: string`

          Human-readable error description.

        - `path: string or null`

          The session's `working_directory`. Null when it could not be identified.

        - `retry_status: BetaManagedAgentsRetryStatusRetrying or BetaManagedAgentsRetryStatusExhausted or BetaManagedAgentsRetryStatusTerminal`

          What the client should do next. Always `exhausted`. Create a new session with another path, or change the sandbox. This error can end a running turn with the stop reason `retries_exhausted`. If the session is already idle, it keeps its stop reason, and no `session.status_idle` event follows.

          - `BetaManagedAgentsRetryStatusRetrying object`

            The server is retrying automatically. Client should wait; the same error type may fire again as retrying, then once as exhausted when the retry budget runs out.

          - `BetaManagedAgentsRetryStatusExhausted object`

            This turn is dead and the session returns to idle. Client may send a new prompt. User messages that the agent has not yet read stay queued for a later turn. If the session has `async_tools` enabled, it can stay `running` with no time limit. The client can send a new prompt before it goes idle, which can end open tool calls. It can also go idle with `requires_action` if a tool call still waits on the client.

          - `BetaManagedAgentsRetryStatusTerminal object`

            The session encountered a terminal error and will transition to `terminated` state.

    - `processed_at: string`

      Timestamp when the error occurred.

      format: date-time

  - `BetaManagedAgentsSessionStatusRescheduledEvent object`

    Indicates the session is recovering from an error state and is rescheduled for execution.

    - `type: "session.status_rescheduled"`

    - `id: string`

      Unique identifier for this event.

    - `processed_at: string`

      Timestamp of status change.

      format: date-time

  - `BetaManagedAgentsSessionStatusRunningEvent object`

    Indicates the session is actively running and the agent is working.

    - `type: "session.status_running"`

    - `id: string`

      Unique identifier for this event.

    - `processed_at: string`

      Timestamp of status change.

      format: date-time

  - `BetaManagedAgentsSessionStatusIdleEvent object`

    Indicates the agent has paused and is awaiting user input.

    - `type: "session.status_idle"`

    - `id: string`

      Unique identifier for this event.

    - `processed_at: string`

      Timestamp of status change.

      format: date-time

    - `stop_details: BetaManagedAgentsSessionRefusalStopDetails or null`

      Structured information about why the session stopped. `null` when there is nothing more to report.

      - `type: "refusal"`

      - `category: "cyber" or "bio" or "frontier_llm" or 3 more or null`

        The policy category that triggered the refusal, or `null` when there is no named category. New values can be added over time.

        - `"cyber"`

        - `"bio"`

        - `"frontier_llm"`

        - `"reasoning_extraction"`

        - `"general_harms"`

        - `"cryptanalysis"`

      - `explanation: string or null`

        Human-readable explanation of the refusal, or `null` when none is available. The wording can change, so do not parse it.

    - `stop_reason: BetaManagedAgentsSessionEndTurn or BetaManagedAgentsSessionRequiresAction or BetaManagedAgentsSessionRetriesExhausted or 2 more`

      - `BetaManagedAgentsSessionEndTurn object`

        The agent completed its turn naturally and is ready for the next user message.

        - `type: "end_turn"`

      - `BetaManagedAgentsSessionRequiresAction object`

        The agent is idle waiting on one or more blocking user-input events (tool confirmation, custom tool result, etc.). Resolving all of them transitions the session back to running. If the session has `async_tools` enabled, it can also go back to running after some of them are resolved, after an accepted `user.message`, or with no input from the client.

        - `type: "requires_action"`

        - `event_ids: array of string`

          The ids of events the agent is blocked on. Resolving fewer than all re-emits `session.status_idle` with the remainder. If the session has `async_tools` enabled, it can go to `running` first, and the next idle event can list other ids. Several idle events can list the same id, so execute each call only once.

      - `BetaManagedAgentsSessionRetriesExhausted object`

        The turn ended because repeated errors exhausted the retry budget or an error escalated to `retry_status: 'exhausted'`.

        - `type: "retries_exhausted"`

      - `BetaManagedAgentsSessionBudgetReached object`

        The agent stopped because the session's tracked list cost reached its budget, or because its usage includes a model with no list price (which the budget cannot measure). Raise the budget to continue — or, if raising is rejected because a model has no list price, remove the budget.

        - `type: "budget_reached"`

      - `BetaManagedAgentsSessionRefusal object`

        The turn ended because the model's response was refused, for example by a safety classifier.

        - `type: "refusal"`

  - `BetaManagedAgentsSessionStatusTerminatedEvent object`

    Indicates the session has terminated, either due to an error or completion.

    - `type: "session.status_terminated"`

    - `id: string`

      Unique identifier for this event.

    - `processed_at: string`

      Timestamp of status change.

      format: date-time

  - `BetaManagedAgentsSessionThreadCreatedEvent object`

    Emitted when a child thread is created. Written to the parent thread's output stream so clients observing the session see child creation.

    - `type: "session.thread_created"`

    - `id: string`

      Unique identifier for this event.

    - `agent_name: string`

      Name of the callable agent the thread runs.

    - `processed_at: string`

      Timestamp when the thread was created.

      format: date-time

    - `session_thread_id: string`

      Public `sthr_` ID of the newly created thread.

    - `workflow_run_id: string or null`

      Identifier of the workflow run that created the thread, or `null` for any other thread.

  - `BetaManagedAgentsSessionThreadStatusRunningEvent object`

    A session thread has begun executing. Emitted on the thread's own stream and cross-posted to the primary stream for child threads.

    - `type: "session.thread_status_running"`

    - `id: string`

      Unique identifier for this event.

    - `agent_name: string`

      Name of the agent the thread runs.

    - `processed_at: string`

      Timestamp of the status transition.

      format: date-time

    - `session_thread_id: string`

      Public sthr_ ID of the thread that started running.

  - `BetaManagedAgentsSessionThreadStatusIdleEvent object`

    A session thread has yielded and is awaiting input. Emitted on the thread's own stream and cross-posted to the primary stream for child threads.

    - `type: "session.thread_status_idle"`

    - `id: string`

      Unique identifier for this event.

    - `agent_name: string`

      Name of the agent the thread runs.

    - `processed_at: string`

      Timestamp of the status transition.

      format: date-time

    - `session_thread_id: string`

      Public sthr_ ID of the thread that went idle.

    - `stop_details: BetaManagedAgentsSessionRefusalStopDetails or null`

      Structured information about why the thread stopped. `null` when there is nothing more to report.

    - `stop_reason: BetaManagedAgentsSessionEndTurn or BetaManagedAgentsSessionRequiresAction or BetaManagedAgentsSessionRetriesExhausted or 2 more`

      - `BetaManagedAgentsSessionEndTurn object`

        The agent completed its turn naturally and is ready for the next user message.

      - `BetaManagedAgentsSessionRequiresAction object`

        The agent is idle waiting on one or more blocking user-input events (tool confirmation, custom tool result, etc.). Resolving all of them transitions the session back to running. If the session has `async_tools` enabled, it can also go back to running after some of them are resolved, after an accepted `user.message`, or with no input from the client.

      - `BetaManagedAgentsSessionRetriesExhausted object`

        The turn ended because repeated errors exhausted the retry budget or an error escalated to `retry_status: 'exhausted'`.

      - `BetaManagedAgentsSessionBudgetReached object`

        The agent stopped because the session's tracked list cost reached its budget, or because its usage includes a model with no list price (which the budget cannot measure). Raise the budget to continue — or, if raising is rejected because a model has no list price, remove the budget.

      - `BetaManagedAgentsSessionRefusal object`

        The turn ended because the model's response was refused, for example by a safety classifier.

  - `BetaManagedAgentsSessionThreadStatusTerminatedEvent object`

    A session thread has terminated and will accept no further input. Emitted on the thread's own stream and cross-posted to the primary stream for child threads.

    - `type: "session.thread_status_terminated"`

    - `id: string`

      Unique identifier for this event.

    - `agent_name: string`

      Name of the agent the thread runs.

    - `processed_at: string`

      Timestamp of the status transition.

      format: date-time

    - `session_thread_id: string`

      Public sthr_ ID of the thread that terminated.

  - `BetaManagedAgentsSessionThreadStatusRescheduledEvent object`

    A session thread hit a transient error and is retrying automatically. Emitted on the thread's own stream and cross-posted to the primary stream for child threads.

    - `type: "session.thread_status_rescheduled"`

    - `id: string`

      Unique identifier for this event.

    - `agent_name: string`

      Name of the agent the thread runs.

    - `processed_at: string`

      Timestamp of the status transition.

      format: date-time

    - `session_thread_id: string`

      Public sthr_ ID of the thread that is retrying.

  - `BetaManagedAgentsBedrockSessionUpdatedEvent object`

    Emitted when a session update changed at least one field. The new configuration applies from the next turn.

    - `type: "session.updated"`

    - `id: string`

      Unique identifier for this event.

      pattern: ^sevt_(local_)?01[1-9A-HJ-NP-Za-km-z]{22}$

    - `processed_at: string`

      Timestamp when the update was applied.

      format: date-time

    - `sent_by: BetaManagedAgentsCallerIdentity or null`

      The caller that made the update. Null when none was recorded.

    - `agent: optional BetaManagedAgentsBedrockSessionAgent`

      The session's effective agent configuration after the update. Present only when the update changed `agent` (tools or mcp_servers); when present it is the full materialised snapshot, not a diff.

      - `type: "agent"`

      - `id: string`

        Unique identifier of the agent.

      - `description: string or null`

        Description of what the agent does. Null if unset.

      - `mcp_servers: array of BetaManagedAgentsGatewayMCPServer`

        MCP servers the agent connects to.

        - `BetaManagedAgentsAWSAgentCoreGatewayMCPServer object`

          MCP server connection through an Amazon Bedrock AgentCore gateway as returned in API responses.

          - `type: "aws_agentcore_gateway"`

          - `gateway_arn: string`

            ARN of the gateway.

          - `name: string`

            Unique name of this server, referenced by mcp_toolset configurations.

      - `model: BetaManagedAgentsModelConfig`

        Model the agent uses.

        - `id: BetaManagedAgentsModel`

          The model that will power your agent.

          See [models](https://docs.anthropic.com/en/docs/models-overview) for additional details and options.

          - `"claude-opus-5-6"`

            Powerful intelligence for coding, knowledge work, and long-running agents

          - `"claude-sonnet-5-6"`

            Efficient model for coding and agents

          - `"claude-fable-5-2"`

            Built for the most ambitious work in coding, enterprise workflows, and the sciences

          - `"claude-haiku-5-5"`

            Fastest model for high-volume, real-time tasks

          - `"claude-sonnet-5-5"`

            Efficient model for coding and agents

          - `"claude-opus-5-5"`

            Powerful intelligence for coding, knowledge work, and long-running agents

          - `"claude-fable-5-1"`

            Frontier intelligence for ambitious tasks across coding, scientific discovery, and enterprise workflows

          - `"claude-sonnet-5"`

            Efficient model for coding and agents

          - `"claude-fable-5"`

            Next generation of intelligence for the hardest knowledge work and coding problems

          - `"claude-opus-5"`

            Powerful intelligence for long-running agents and coding

          - `"claude-opus-4-8"`

            Powerful intelligence for long-running agents and coding

          - `"claude-opus-4-7"`

            Powerful intelligence for long-running agents and coding

          - `"claude-opus-4-6"`

            Powerful intelligence for long-running agents and coding

          - `"claude-sonnet-4-6"`

            Best combination of speed and intelligence

          - `"claude-haiku-4-5"`

          - `"claude-haiku-4-5-20251001"`

          - `"claude-opus-4-5"`

            **Deprecated**: Will reach end-of-life on January 22, 2027. Please migrate to claude-opus-5-5. Visit https://docs.anthropic.com/en/docs/resources/model-deprecations for more information.

            Powerful intelligence for long-running agents and coding

          - `"claude-opus-4-5-20251101"`

            **Deprecated**: Will reach end-of-life on January 22, 2027. Please migrate to claude-opus-5-5. Visit https://docs.anthropic.com/en/docs/resources/model-deprecations for more information.

            Powerful intelligence for long-running agents and coding

          - `string`

        - `effort: optional BetaManagedAgentsEffortLow or BetaManagedAgentsEffortMedium or BetaManagedAgentsEffortHigh or 2 more`

          How hard Claude works on each inference call. One of `low`, `medium`, `high`, `xhigh`, `max`. Always present; resolved to the per-model default at save time when not supplied.

          - `BetaManagedAgentsEffortLow object`

            Low effort. Favors latency over reasoning depth.

            - `type: "low"`

          - `BetaManagedAgentsEffortMedium object`

            Medium effort. Balances latency and reasoning depth.

            - `type: "medium"`

          - `BetaManagedAgentsEffortHigh object`

            High effort. Favors reasoning depth.

            - `type: "high"`

          - `BetaManagedAgentsEffortXHigh object`

            Extra-high effort. Not all models accept this level.

            - `type: "xhigh"`

          - `BetaManagedAgentsEffortMax object`

            Maximum effort. Favors reasoning depth over latency.

            - `type: "max"`

        - `inference_geo: optional string`

          Geographic region for model inference. When unset, requests fall through to the workspace's default_inference_geo.

        - `speed: optional "standard" or "fast"`

          Inference speed mode. `fast` provides significantly faster output token generation at premium pricing. Defaults to `standard`. Not all models support `fast`; invalid combinations are rejected at create time.

          - `"standard"`

          - `"fast"`

      - `multiagent: BetaManagedAgentsBedrockSessionMultiagent or null`

        Resolved multiagent orchestration configuration. Null when the agent is single-threaded.

        - `BetaManagedAgentsBedrockSessionMultiagentCoordinator object`

          Resolved coordinator topology with full agent definitions for each roster member.

          - `type: "coordinator"`

          - `agents: array of BetaManagedAgentsBedrockSessionRosterEntry`

            Full `agent` definitions the coordinator may spawn as session threads.

            - `BetaManagedAgentsBedrockSessionThreadAgent object`

              Resolved `agent` definition for a single `session_thread` on Amazon Bedrock. Snapshot of the agent at thread creation time. The multiagent roster is not repeated here; read it from the session's `agent`.

              - `type: "agent"`

              - `id: string`

                Unique identifier of the agent.

              - `description: string or null`

                Description of what the agent does. Null if unset.

              - `mcp_servers: array of BetaManagedAgentsGatewayMCPServer`

                MCP servers the agent connects to.

                - `BetaManagedAgentsAWSAgentCoreGatewayMCPServer object`

                  MCP server connection through an Amazon Bedrock AgentCore gateway as returned in API responses.

              - `model: BetaManagedAgentsModelConfig`

                Model the agent uses.

              - `name: string`

                Human-readable name of the agent.

              - `skills: array of BetaManagedAgentsSandboxSkill`

                Folders of skills available to the agent, with `{session_id}` filled in.

                - `BetaManagedAgentsSandboxPathSkill object`

                  A folder in the session's sandbox that contains skills, as returned in API responses.

                  - `type: "sandbox_path"`

                  - `path: string`

                    Absolute path of the folder.

                - `BetaManagedAgentsS3MountSkill object`

                  An S3 folder that contains skills, as returned in API responses.

                  - `type: "s3_mount"`

                  - `mount_path: string`

                    Where the folder is mounted in the sandbox.

                  - `region: string`

                    AWS Region of the bucket.

                  - `s3_uri: string`

                    The S3 folder, with exactly one trailing `/`. `{session_id}` is returned as written.

              - `system: string or null`

                System prompt. Null if unset.

              - `tools: array of BetaManagedAgentsBedrockAgentTool`

                Tool configurations available to the agent.

                - `BetaManagedAgentsAgentToolset20260401 object`

                  - `type: "agent_toolset_20260401"`

                  - `configs: array of BetaManagedAgentsAgentToolConfig`

                    - `BetaManagedAgentsBashToolConfig object`

                      Configuration for the bash tool.

                      - `type: "bash"`

                      - `enabled: boolean`

                      - `name: "bash"`

                      - `permission_policy: BetaManagedAgentsAlwaysAllowPolicy or BetaManagedAgentsAlwaysAskPolicy or BetaManagedAgentsAutoPolicy`

                        Permission policy for tool execution.

                        - `BetaManagedAgentsAlwaysAllowPolicy object`

                          Tool calls are automatically approved without user confirmation.

                          - `type: "always_allow"`

                        - `BetaManagedAgentsAlwaysAskPolicy object`

                          Tool calls require user confirmation before execution.

                          - `type: "always_ask"`

                        - `BetaManagedAgentsAutoPolicy object`

                          The server decides each tool call individually: it judges, from the tool, its input, and the session content so far, whether the call is safe to execute or high-risk, and evaluates it to allow when judged safe and to deny when judged high-risk. A call the server cannot reach a judgement on evaluates to ask, or for some causes to deny, for example when the organization is out of credits or has reached a spend limit.

                          - `type: "auto"`

                    - `BetaManagedAgentsEditToolConfig object`

                      Configuration for the edit tool.

                      - `type: "edit"`

                      - `enabled: boolean`

                      - `name: "edit"`

                      - `permission_policy: BetaManagedAgentsAlwaysAllowPolicy or BetaManagedAgentsAlwaysAskPolicy or BetaManagedAgentsAutoPolicy`

                        Permission policy for tool execution.

                        - `BetaManagedAgentsAlwaysAllowPolicy object`

                          Tool calls are automatically approved without user confirmation.

                        - `BetaManagedAgentsAlwaysAskPolicy object`

                          Tool calls require user confirmation before execution.

                        - `BetaManagedAgentsAutoPolicy object`

                          The server decides each tool call individually: it judges, from the tool, its input, and the session content so far, whether the call is safe to execute or high-risk, and evaluates it to allow when judged safe and to deny when judged high-risk. A call the server cannot reach a judgement on evaluates to ask, or for some causes to deny, for example when the organization is out of credits or has reached a spend limit.

                    - `BetaManagedAgentsReadToolConfig object`

                      Configuration for the read tool.

                      - `type: "read"`

                      - `enabled: boolean`

                      - `name: "read"`

                      - `permission_policy: BetaManagedAgentsAlwaysAllowPolicy or BetaManagedAgentsAlwaysAskPolicy or BetaManagedAgentsAutoPolicy`

                        Permission policy for tool execution.

                        - `BetaManagedAgentsAlwaysAllowPolicy object`

                          Tool calls are automatically approved without user confirmation.

                        - `BetaManagedAgentsAlwaysAskPolicy object`

                          Tool calls require user confirmation before execution.

                        - `BetaManagedAgentsAutoPolicy object`

                          The server decides each tool call individually: it judges, from the tool, its input, and the session content so far, whether the call is safe to execute or high-risk, and evaluates it to allow when judged safe and to deny when judged high-risk. A call the server cannot reach a judgement on evaluates to ask, or for some causes to deny, for example when the organization is out of credits or has reached a spend limit.

                    - `BetaManagedAgentsWriteToolConfig object`

                      Configuration for the write tool.

                      - `type: "write"`

                      - `enabled: boolean`

                      - `name: "write"`

                      - `permission_policy: BetaManagedAgentsAlwaysAllowPolicy or BetaManagedAgentsAlwaysAskPolicy or BetaManagedAgentsAutoPolicy`

                        Permission policy for tool execution.

                        - `BetaManagedAgentsAlwaysAllowPolicy object`

                          Tool calls are automatically approved without user confirmation.

                        - `BetaManagedAgentsAlwaysAskPolicy object`

                          Tool calls require user confirmation before execution.

                        - `BetaManagedAgentsAutoPolicy object`

                          The server decides each tool call individually: it judges, from the tool, its input, and the session content so far, whether the call is safe to execute or high-risk, and evaluates it to allow when judged safe and to deny when judged high-risk. A call the server cannot reach a judgement on evaluates to ask, or for some causes to deny, for example when the organization is out of credits or has reached a spend limit.

                    - `BetaManagedAgentsGlobToolConfig object`

                      Configuration for the glob tool.

                      - `type: "glob"`

                      - `enabled: boolean`

                      - `name: "glob"`

                      - `permission_policy: BetaManagedAgentsAlwaysAllowPolicy or BetaManagedAgentsAlwaysAskPolicy or BetaManagedAgentsAutoPolicy`

                        Permission policy for tool execution.

                        - `BetaManagedAgentsAlwaysAllowPolicy object`

                          Tool calls are automatically approved without user confirmation.

                        - `BetaManagedAgentsAlwaysAskPolicy object`

                          Tool calls require user confirmation before execution.

                        - `BetaManagedAgentsAutoPolicy object`

                          The server decides each tool call individually: it judges, from the tool, its input, and the session content so far, whether the call is safe to execute or high-risk, and evaluates it to allow when judged safe and to deny when judged high-risk. A call the server cannot reach a judgement on evaluates to ask, or for some causes to deny, for example when the organization is out of credits or has reached a spend limit.

                    - `BetaManagedAgentsGrepToolConfig object`

                      Configuration for the grep tool.

                      - `type: "grep"`

                      - `enabled: boolean`

                      - `name: "grep"`

                      - `permission_policy: BetaManagedAgentsAlwaysAllowPolicy or BetaManagedAgentsAlwaysAskPolicy or BetaManagedAgentsAutoPolicy`

                        Permission policy for tool execution.

                        - `BetaManagedAgentsAlwaysAllowPolicy object`

                          Tool calls are automatically approved without user confirmation.

                        - `BetaManagedAgentsAlwaysAskPolicy object`

                          Tool calls require user confirmation before execution.

                        - `BetaManagedAgentsAutoPolicy object`

                          The server decides each tool call individually: it judges, from the tool, its input, and the session content so far, whether the call is safe to execute or high-risk, and evaluates it to allow when judged safe and to deny when judged high-risk. A call the server cannot reach a judgement on evaluates to ask, or for some causes to deny, for example when the organization is out of credits or has reached a spend limit.

                    - `BetaManagedAgentsWebFetchToolConfig object`

                      Configuration for the web_fetch tool.

                      - `type: "web_fetch"`

                      - `enabled: boolean`

                      - `name: "web_fetch"`

                      - `permission_policy: BetaManagedAgentsAlwaysAllowPolicy or BetaManagedAgentsAlwaysAskPolicy or BetaManagedAgentsAutoPolicy`

                        Permission policy for tool execution.

                        - `BetaManagedAgentsAlwaysAllowPolicy object`

                          Tool calls are automatically approved without user confirmation.

                        - `BetaManagedAgentsAlwaysAskPolicy object`

                          Tool calls require user confirmation before execution.

                        - `BetaManagedAgentsAutoPolicy object`

                          The server decides each tool call individually: it judges, from the tool, its input, and the session content so far, whether the call is safe to execute or high-risk, and evaluates it to allow when judged safe and to deny when judged high-risk. A call the server cannot reach a judgement on evaluates to ask, or for some causes to deny, for example when the organization is out of credits or has reached a spend limit.

                      - `url_sources: BetaManagedAgentsWebFetchURLSources or null`

                        Which sources contribute URLs the tool may fetch, always in the object form. Null when not set, which allows every source.

                        - `client_tool_results: BetaManagedAgentsWebFetchURLSourceToolFilter or null`

                          Which custom tools' results contribute URLs that may be fetched. Null when not set, which allows every custom tool's results.

                          - `BetaManagedAgentsWebFetchURLSourceAll object`

                            Every URL from this source may be fetched. This is the default.

                            - `type: "all"`

                          - `BetaManagedAgentsWebFetchURLSourceNone object`

                            This source contributes no URLs that may be fetched.

                            - `type: "none"`

                          - `BetaManagedAgentsWebFetchURLSourceOnly object`

                            Only the named tools' results contribute URLs that may be fetched.

                            - `type: "only"`

                            - `tools: array of BetaManagedAgentsWebFetchURLSourceToolReference`

                              The tools whose results contribute. Between 1 and 128 entries, each with a different name. An empty list is rejected; use "none" to allow no tool's results.

                              - `type: "tool_reference"`

                                Must be "tool_reference".

                              - `name: string`

                                Name of the tool. Compared exactly, so upper and lower case letters are different.

                                minLength: 1, maxLength: 128

                          - `BetaManagedAgentsWebFetchURLSourceExcept object`

                            Every tool's results contribute URLs that may be fetched, except the named tools' results.

                            - `type: "except"`

                            - `tools: array of BetaManagedAgentsWebFetchURLSourceToolReference`

                              The tools whose results do not contribute. Between 1 and 128 entries, each with a different name. An empty list is rejected; use "all" to leave out no tool's results.

                              - `type: "tool_reference"`

                                Must be "tool_reference".

                              - `name: string`

                                Name of the tool. Compared exactly, so upper and lower case letters are different.

                                minLength: 1, maxLength: 128

                        - `server_tool_results: BetaManagedAgentsWebFetchURLSourceToolFilter or null`

                          Which of the web_search and web_fetch tools' results contribute URLs that may be fetched. Null when not set, which allows both.

                        - `user_input: BetaManagedAgentsWebFetchURLSourceUserInput or null`

                          Whether URLs in the text of user messages may be fetched. Null when not set, which allows them.

                          - `BetaManagedAgentsWebFetchURLSourceAll object`

                            Every URL from this source may be fetched. This is the default.

                          - `BetaManagedAgentsWebFetchURLSourceNone object`

                            This source contributes no URLs that may be fetched.

                      - `allowed_domains: optional array of string`

                      - `blocked_domains: optional array of string`

                      - `max_content_tokens: optional number or null`

                        format: int32

                    - `BetaManagedAgentsWebSearchToolConfig object`

                      Configuration for the web_search tool.

                      - `type: "web_search"`

                      - `enabled: boolean`

                      - `name: "web_search"`

                      - `permission_policy: BetaManagedAgentsAlwaysAllowPolicy or BetaManagedAgentsAlwaysAskPolicy or BetaManagedAgentsAutoPolicy`

                        Permission policy for tool execution.

                        - `BetaManagedAgentsAlwaysAllowPolicy object`

                          Tool calls are automatically approved without user confirmation.

                        - `BetaManagedAgentsAlwaysAskPolicy object`

                          Tool calls require user confirmation before execution.

                        - `BetaManagedAgentsAutoPolicy object`

                          The server decides each tool call individually: it judges, from the tool, its input, and the session content so far, whether the call is safe to execute or high-risk, and evaluates it to allow when judged safe and to deny when judged high-risk. A call the server cannot reach a judgement on evaluates to ask, or for some causes to deny, for example when the organization is out of credits or has reached a spend limit.

                      - `allowed_domains: optional array of string`

                      - `blocked_domains: optional array of string`

                      - `user_location: optional BetaManagedAgentsUserLocation or null`

                        Approximate user location for search result localization.

                        - `type: "approximate"`

                          Location precision. Only "approximate" is supported.

                        - `city: optional string or null`

                          City name.

                          minLength: 1, maxLength: 255

                        - `country: optional string or null`

                          Two-letter ISO 3166-1 country code, uppercase.

                          pattern: ^[A-Z]{2}$

                        - `region: optional string or null`

                          Region or state name.

                          minLength: 1, maxLength: 255

                        - `timezone: optional string or null`

                          IANA timezone identifier, e.g. "America/Los_Angeles".

                          minLength: 1, maxLength: 255

                  - `default_config: BetaManagedAgentsAgentToolsetDefaultConfig`

                    Resolved default configuration for agent tools.

                    - `enabled: boolean`

                    - `permission_policy: BetaManagedAgentsAlwaysAllowPolicy or BetaManagedAgentsAlwaysAskPolicy or BetaManagedAgentsAutoPolicy`

                      Permission policy for tool execution.

                      - `BetaManagedAgentsAlwaysAllowPolicy object`

                        Tool calls are automatically approved without user confirmation.

                      - `BetaManagedAgentsAlwaysAskPolicy object`

                        Tool calls require user confirmation before execution.

                      - `BetaManagedAgentsAutoPolicy object`

                        The server decides each tool call individually: it judges, from the tool, its input, and the session content so far, whether the call is safe to execute or high-risk, and evaluates it to allow when judged safe and to deny when judged high-risk. A call the server cannot reach a judgement on evaluates to ask, or for some causes to deny, for example when the organization is out of credits or has reached a spend limit.

                - `BetaManagedAgentsMCPToolset object`

                  - `type: "mcp_toolset"`

                  - `configs: array of BetaManagedAgentsMCPToolConfig`

                    - `enabled: boolean`

                    - `name: string`

                    - `permission_policy: BetaManagedAgentsAlwaysAllowPolicy or BetaManagedAgentsAlwaysAskPolicy or BetaManagedAgentsAutoPolicy`

                      Permission policy for tool execution.

                      - `BetaManagedAgentsAlwaysAllowPolicy object`

                        Tool calls are automatically approved without user confirmation.

                      - `BetaManagedAgentsAlwaysAskPolicy object`

                        Tool calls require user confirmation before execution.

                      - `BetaManagedAgentsAutoPolicy object`

                        The server decides each tool call individually: it judges, from the tool, its input, and the session content so far, whether the call is safe to execute or high-risk, and evaluates it to allow when judged safe and to deny when judged high-risk. A call the server cannot reach a judgement on evaluates to ask, or for some causes to deny, for example when the organization is out of credits or has reached a spend limit.

                  - `default_config: BetaManagedAgentsMCPToolsetDefaultConfig`

                    Resolved default configuration for all tools from an MCP server.

                    - `enabled: boolean`

                    - `permission_policy: BetaManagedAgentsAlwaysAllowPolicy or BetaManagedAgentsAlwaysAskPolicy or BetaManagedAgentsAutoPolicy`

                      Permission policy for tool execution.

                      - `BetaManagedAgentsAlwaysAllowPolicy object`

                        Tool calls are automatically approved without user confirmation.

                      - `BetaManagedAgentsAlwaysAskPolicy object`

                        Tool calls require user confirmation before execution.

                      - `BetaManagedAgentsAutoPolicy object`

                        The server decides each tool call individually: it judges, from the tool, its input, and the session content so far, whether the call is safe to execute or high-risk, and evaluates it to allow when judged safe and to deny when judged high-risk. A call the server cannot reach a judgement on evaluates to ask, or for some causes to deny, for example when the organization is out of credits or has reached a spend limit.

                  - `mcp_server_name: string`

                - `BetaManagedAgentsCustomTool object`

                  A custom tool as returned in API responses.

                  - `type: "custom"`

                  - `description: string`

                  - `input_schema: BetaManagedAgentsCustomToolInputSchema`

                    JSON Schema for custom tool input parameters.

                    - `type: "object"`

                    - `properties: optional map[unknown] or null`

                    - `required: optional array of string or null`

                  - `name: string`

                  - `permission_policy: optional BetaManagedAgentsAlwaysAllowPolicy or BetaManagedAgentsAlwaysAskPolicy or BetaManagedAgentsAutoPolicy`

                    Permission policy for this tool. Can be absent when none was set, which means always_allow.

                    - `BetaManagedAgentsAlwaysAllowPolicy object`

                      Tool calls are automatically approved without user confirmation.

                    - `BetaManagedAgentsAlwaysAskPolicy object`

                      Tool calls require user confirmation before execution.

                    - `BetaManagedAgentsAutoPolicy object`

                      The server decides each tool call individually: it judges, from the tool, its input, and the session content so far, whether the call is safe to execute or high-risk, and evaluates it to allow when judged safe and to deny when judged high-risk. A call the server cannot reach a judgement on evaluates to ask, or for some causes to deny, for example when the organization is out of credits or has reached a spend limit.

                - `BetaManagedAgentsMemoryToolset20261030 object`

                  The memory toolset of an agent, with every default filled in.

                  - `type: "memory_toolset_20261030"`

                  - `configs: array of BetaManagedAgentsMemoryToolConfig`

                    The entries the request sent, in its order. Empty if it sent none.

                    - `type: BetaManagedAgentsMemoryToolName`

                      The same value as `name`.

                      - `"memory_list"`

                      - `"memory_read"`

                      - `"memory_search"`

                      - `"memory_write"`

                      - `"memory_str_replace"`

                      - `"memory_append"`

                      - `"memory_delete"`

                    - `enabled: boolean`

                    - `name: BetaManagedAgentsMemoryToolName`

                      Memory tool identifier. `memory_list`, `memory_read` and `memory_search` read. `memory_write`, `memory_str_replace`, `memory_append` and `memory_delete` write.

                    - `permission_policy: BetaManagedAgentsAlwaysAllowPolicy or BetaManagedAgentsAlwaysAskPolicy or BetaManagedAgentsAutoPolicy`

                      Permission policy for tool execution.

                      - `BetaManagedAgentsAlwaysAllowPolicy object`

                        Tool calls are automatically approved without user confirmation.

                      - `BetaManagedAgentsAlwaysAskPolicy object`

                        Tool calls require user confirmation before execution.

                      - `BetaManagedAgentsAutoPolicy object`

                        The server decides each tool call individually: it judges, from the tool, its input, and the session content so far, whether the call is safe to execute or high-risk, and evaluates it to allow when judged safe and to deny when judged high-risk. A call the server cannot reach a judgement on evaluates to ask, or for some causes to deny, for example when the organization is out of credits or has reached a spend limit.

                  - `default_config: BetaManagedAgentsAgentToolsetDefaultConfig`

                    Resolved default configuration for agent tools.

              - `version: number`

                Version of the agent the snapshot was taken from.

                format: int32

      - `name: string`

        Human-readable name of the agent.

      - `skills: array of BetaManagedAgentsSandboxSkill`

        Folders of skills available to the agent, with `{session_id}` filled in.

        - `BetaManagedAgentsSandboxPathSkill object`

          A folder in the session's sandbox that contains skills, as returned in API responses.

        - `BetaManagedAgentsS3MountSkill object`

          An S3 folder that contains skills, as returned in API responses.

      - `system: string or null`

        System prompt. Null if unset.

      - `tools: array of BetaManagedAgentsBedrockAgentTool`

        Tool configurations available to the agent.

        - `BetaManagedAgentsAgentToolset20260401 object`

        - `BetaManagedAgentsMCPToolset object`

        - `BetaManagedAgentsCustomTool object`

          A custom tool as returned in API responses.

        - `BetaManagedAgentsMemoryToolset20261030 object`

          The memory toolset of an agent, with every default filled in.

      - `version: number`

        Version of the agent the session was created from.

        format: int32

    - `budget: optional BetaManagedAgentsBudgetLimit or null`

      The session's budget after the update: the new budget when set or replaced, or null when the update removed it. Present only when the update changed the budget.

      - `type: "limit"`

      - `max_list_cost: BetaMonetaryAmount`

        Maximum list cost the session may accrue. List price is used regardless of any negotiated discount, so the cap fires at or before the actual charge.

        - `amount: string`

          Amount in minor units of the currency, as an integer decimal string with no leading zeros: "2500" is $25.00 and "50" is fifty cents. A string rather than a number so no float rounding is ever applied.

          maxLength: 19, pattern: ^(0|[1-9]\d*)$

        - `currency: BetaCurrency`

          Uppercase ISO-4217 currency code. `USD` is the only currency currently supported; the accepted set is closed and grows only when a new currency is priced.

    - `metadata: optional map[string]`

      The session's full metadata after the update, when this field has entries. If the field is absent or `{}`, the metadata did not change or was cleared. To get the metadata, read the session.

    - `title: optional string`

      The session's new title. Present only when the update changed it.

  - `BetaManagedAgentsSessionDeletedEvent object`

    Emitted when a session has been deleted. Terminates any active event stream — no further events will be emitted for this session.

    - `type: "session.deleted"`

    - `id: string`

      Unique identifier for this event.

    - `processed_at: string`

      Timestamp when the session was deleted.

      format: date-time

  - `BetaManagedAgentsSessionUsageEvent object`

    Periodic snapshot of the session's cumulative usage and tracked list cost.

    - `type: "session.usage"`

    - `id: string`

      Unique identifier for this event.

    - `processed_at: string`

      Timestamp when the snapshot was taken.

      format: date-time

    - `usage: BetaManagedAgentsSessionUsageSnapshot`

      The session's cumulative usage at the snapshot time.

      - `active_seconds: optional number`

        Cumulative time in seconds during which the session had at least one thread in running status. Overlapping activity from concurrent threads is counted once. This is the duration the session's runtime cost is priced on.

        format: double

      - `cache_creation: optional BetaManagedAgentsCacheCreationUsage`

        Tokens used to create prompt cache entries, broken down by cache TTL.

        - `ephemeral_1h_input_tokens: optional number`

          Tokens used to create 1-hour ephemeral cache entries.

          format: int64

        - `ephemeral_5m_input_tokens: optional number`

          Tokens used to create 5-minute ephemeral cache entries.

          format: int64

      - `cache_read_input_tokens: optional number`

        Total tokens read from prompt cache.

        format: int64

      - `input_tokens: optional number`

        Total input tokens consumed across all turns.

        format: int64

      - `list_cost: optional BetaMonetaryAmount`

        Cumulative list cost of the session across all turns, priced at public list rates.

      - `output_tokens: optional number`

        Total output tokens generated across all turns.

        format: int64

      - `server_tool_use: optional BetaManagedAgentsServerToolUsage`

        Cumulative server-executed tool usage across all turns.

        - `web_fetch_requests: optional number`

          Number of server-executed web fetch requests.

          format: int32

        - `web_search_requests: optional number`

          Number of server-executed web search requests.

          format: int32

    - `budget: optional BetaManagedAgentsBudgetLimit or null`

      The session's configured budget at the snapshot time, or null when the session has no budget.

  - `BetaManagedAgentsBedrockAgentMCPElicitationEvent object`

    An MCP server needs a person to act before it can finish a tool call, for example to sign in or give consent at a link. MCP calls this an elicitation. The person is the one who signed in through an identity provider and created the session: the `person_actor` in the session's `created_by`. The service sends this event only on a session that a person created and whose agent names a gateway that takes the person's token. On any other session, for example one whose `created_by` is a `role_actor`, a tool call whose MCP server asks ends with an error result.

    Show the request to the person, then send a `user.mcp_elicitation_response` event. Until then, or until a `user.interrupt` reaches the thread, the call waits. Such an interrupt ends the tool call with an error result, and the service applies no answer after it. The wait has no default answer and no time limit, but you can answer only while the session accepts events: a terminated or archived session accepts none. If the person needs a new link, send `accept`. A new link comes only if the MCP server asks again.

    Act on this event when it arrives. Do not wait for `session.status_idle`, which comes only when every thread is idle. The `session.thread_status_idle` event of the waiting thread has `stop_reason.type` `requires_action`, and its `stop_reason.event_ids` holds this event's id.

    - `type: "agent.mcp_elicitation"`

    - `id: string`

      Identifier for this event. A child thread's event has two copies, one in each stream, with the same id. A `user.mcp_elicitation_response` names it in `mcp_elicitation_id`.

      pattern: ^sevt_(local_)?01[1-9A-HJ-NP-Za-km-z]{22}$

    - `mcp_server_name: string`

      Name of the MCP server that asks. It is the same name as on the `agent.mcp_tool_use` event of the waiting call, and it names an entry of `mcp_servers` on the agent whose thread made the call.

    - `mcp_tool_use_id: string`

      The id of the `agent.mcp_tool_use` event of the waiting call. That event has the tool's name. If a child thread made the call, that event may be in the child thread's stream and not in the primary thread's stream. On the primary thread's copy of this event, `session_thread_id` names that thread.

      pattern: ^sevt_(local_)?01[1-9A-HJ-NP-Za-km-z]{22}$

    - `processed_at: string`

      Timestamp when this event was processed.

      format: date-time

    - `request: BetaManagedAgentsBedrockMCPElicitationRequest`

      What the MCP server asks the person to do.

      - `BetaManagedAgentsBedrockMCPElicitationURLRequest object`

        A link that the MCP server asks the person to open. The MCP server writes both the link and the message, and the service checks the form of the link and its host, not the page that it leads to. Every AWS account shares that host, so the host does not show who made the link or where it leads. Treat the link and the message as untrusted content from the MCP server. Show the person the whole link and which MCP server asks (`mcp_server_name` on the `agent.mcp_elicitation` event). Do not fetch or open the link until the person chooses to. Open it in a browser view that neither your application nor a model can read.

        - `type: "url"`

        - `message: string`

          Plain text from the MCP server, at most 10,000 characters. Empty when the MCP server gave none. The service takes the link out of this text: a word that holds the link's host reads `[link removed]`, and the whole text reads `[link removed]` when another word holds a part of the link that can be secret. Show it as plain text. Do not turn any address in it into a clickable link.

        - `url: string or null`

          The link, an `https` address of at most 8,192 bytes on the host `bedrock-agentcore.{region}.amazonaws.com`, where `{region}` is the AWS Region in the gateway's `gateway_arn`, with no port, user name or password. Only the person who created the session can read it. Every other caller gets null: to get the link, your application must read this event while signed in as that person.

    - `session_thread_id: string or null`

      The id of the child thread that made the call. It has a value only on the copy of this event in the primary thread's stream. Null on the child thread's own stream, and when the primary thread made the call. Both copies have the same `id`, so answer once.

      pattern: ^sthr_(local_)?01[1-9A-HJ-NP-Za-km-z]{22}$

  - `BetaManagedAgentsBedrockUserMCPElicitationResponseEvent object`

    An answer to an `agent.mcp_elicitation`, as the service returns it. The event list holds only the answer that the service applied. The response to your send-events request holds this event for every answer, even for an answer that the service did not apply.

    - `type: "user.mcp_elicitation_response"`

    - `id: string`

      Unique identifier for this event.

      pattern: ^sevt_(local_)?01[1-9A-HJ-NP-Za-km-z]{22}$

    - `mcp_elicitation_id: string`

      The id of the `agent.mcp_elicitation` event that this answers.

      pattern: ^sevt_(local_)?01[1-9A-HJ-NP-Za-km-z]{22}$

    - `processed_at: string or null`

      Timestamp when the service applied the answer. Null until then, so it is always null in the response to your send-events request.

      format: date-time

    - `response: BetaManagedAgentsBedrockMCPElicitationResponse`

      The answer. More types can be added: if you read a type that you do not recognize, treat the elicitation as answered.

      - `BetaManagedAgentsBedrockMCPElicitationAccept object`

        Send this in any of three cases: your application has completed the consent (see the parameters of `user.mcp_elicitation_response`), the person has already given the same consent at a different link, or the person needs a new link. The service then makes the tool call again with the same input, and writes no second `agent.mcp_tool_use` event. If the tool is by then removed or disabled, or the `mcp_servers` entry of that name has changed, the service does not make the call, and the tool call ends with an error result. If the first call already changed something, that change can happen twice. `accept` does not show that the consent succeeded: only the MCP server knows that, and it can ask again with a new `agent.mcp_elicitation`.

        - `type: "accept"`

      - `BetaManagedAgentsBedrockMCPElicitationDecline object`

        The person said no. The tool call ends with an error result.

        - `type: "decline"`

      - `BetaManagedAgentsBedrockMCPElicitationCancel object`

        The person left without choosing. The tool call ends with an error result.

        - `type: "cancel"`

    - `sent_by: BetaManagedAgentsCallerIdentity or null`

      The caller that sent this event. Null when no sender was recorded.

    - `session_thread_id: string or null`

      The id of the child thread that waited. Null if the primary thread made the call. It can also be null in the response to your send-events request, for an answer that the service did not apply. This event is in the primary thread's stream.

      pattern: ^sthr_(local_)?01[1-9A-HJ-NP-Za-km-z]{22}$

  - `BetaManagedAgentsSpanModelRequestStartEvent object`

    Emitted when a model request is initiated by the agent.

    - `type: "span.model_request_start"`

    - `id: string`

      Unique identifier for this event.

    - `processed_at: string`

      Timestamp when the model request started.

      format: date-time

  - `BetaManagedAgentsSpanModelRequestEndEvent object`

    Emitted when a model request completes.

    - `type: "span.model_request_end"`

    - `id: string`

      Unique identifier for this event.

    - `is_error: boolean or null`

      Whether the model request resulted in an error.

    - `model_request_start_id: string`

      The id of the corresponding `span.model_request_start` event.

    - `model_usage: BetaManagedAgentsSpanModelUsage`

      Token usage for this model request.

      - `cache_creation_input_tokens: number`

        Tokens used to create prompt cache in this request.

        format: int32

      - `cache_read_input_tokens: number`

        Tokens read from prompt cache in this request.

        format: int32

      - `input_tokens: number`

        Input tokens consumed by this request.

        format: int32

      - `output_tokens: number`

        Output tokens generated by this request.

        format: int32

      - `speed: optional "standard" or "fast" or null`

        Inference speed tier this request actually ran at. Mirrors `usage.speed` on /v1/messages. Only present when the fast-mode beta is active.

        - `"standard"`

        - `"fast"`

    - `processed_at: string`

      Timestamp when the model request completed.

      format: date-time

  - `BetaManagedAgentsSpanOutcomeEvaluationStartEvent object`

    Emitted when an outcome evaluation cycle begins.

    - `type: "span.outcome_evaluation_start"`

    - `id: string`

      Unique identifier for this event.

    - `iteration: number`

      0-indexed revision cycle. 0 is the first evaluation; 1 is the re-evaluation after the first revision; etc.

      format: int32

    - `outcome_id: string`

      The `outc_` ID of the outcome being evaluated.

    - `processed_at: string`

      Timestamp when outcome evaluation started.

      format: date-time

  - `BetaManagedAgentsSpanOutcomeEvaluationOngoingEvent object`

    Periodic heartbeat emitted while an outcome evaluation cycle is in progress. Distinguishes 'evaluation is actively running' from 'evaluation is stuck' between the corresponding `span.outcome_evaluation_start` and `span.outcome_evaluation_end` events.

    - `type: "span.outcome_evaluation_ongoing"`

    - `id: string`

      Unique identifier for this event.

    - `iteration: number`

      0-indexed revision cycle, matching the corresponding `span.outcome_evaluation_start`.

      format: int32

    - `outcome_id: string`

      The `outc_` ID of the outcome being evaluated.

    - `processed_at: string`

      Timestamp when this heartbeat was emitted.

      format: date-time

  - `BetaManagedAgentsSpanOutcomeEvaluationEndEvent object`

    Emitted when an outcome evaluation cycle completes. Carries the verdict and aggregate token usage. A verdict of `needs_revision` means another evaluation cycle follows; `satisfied`, `max_iterations_reached`, `failed`, or `interrupted` are terminal — no further evaluation cycles follow.

    - `type: "span.outcome_evaluation_end"`

    - `id: string`

      Unique identifier for this event.

    - `explanation: string`

      Human-readable explanation of the verdict. For `needs_revision`, describes which criteria failed and why.

    - `iteration: number`

      0-indexed revision cycle, matching the corresponding `span.outcome_evaluation_start`.

      format: int32

    - `outcome_evaluation_start_id: string`

      The id of the corresponding `span.outcome_evaluation_start` event.

    - `outcome_id: string`

      The `outc_` ID of the outcome being evaluated.

    - `processed_at: string`

      Timestamp when outcome evaluation ended.

      format: date-time

    - `result: string`

      Evaluation verdict. 'satisfied': criteria met, session goes idle. 'needs_revision': criteria not met, another revision cycle follows. 'max_iterations_reached': evaluation budget exhausted with criteria still unmet — one final acknowledgment turn follows before the session goes idle, but no further evaluation runs. 'failed': grader determined the rubric does not apply to the deliverables. 'interrupted': user sent an interrupt while evaluation was in progress.

    - `usage: BetaManagedAgentsSpanModelUsage`

      Aggregate token usage for this evaluation cycle. Sums across all grader model requests within the cycle.

  - `BetaManagedAgentsStartEvent object`

    Opens a preview of a buffered event. Carries the previewed event's type and id only. Followed by zero or more event_delta events with the same event id, normally concluded by the buffered event carrying that id. If the producing model request ends without that event (an error or interrupt mid-stream), its terminal span.model_request_end closes the preview. Only sent on stream connections that opt in via event_deltas; never appears in event history.

    - `type: "event_start"`

    - `event: BetaManagedAgentsStartEventPreview`

      The previewed event's type and id. The event type determines which delta types the preview's event_delta events carry: agent.message events stream content_delta fragments; agent.thinking previews are start-only — no deltas follow, and the buffered agent.thinking with the same id concludes them.

      - `BetaManagedAgentsAgentMessagePreview object`

        - `type: "agent.message"`

        - `id: string`

          The id the buffered agent.message will carry if it is emitted. Matches the event_id on this preview's event_delta events.

      - `BetaManagedAgentsAgentThinkingPreview object`

        - `type: "agent.thinking"`

        - `id: string`

          The id the buffered agent.thinking will carry if it is emitted. Start-only — no event_delta events follow.

  - `BetaManagedAgentsDeltaEvent object`

    An incremental update to an event that is still being streamed. Deltas are best-effort and may stop early; when the buffered event with id == event_id is produced it carries the complete content. A model request that ends early (an error or interrupt) produces no buffered event — its terminal span.model_request_end closes the preview. Only sent on stream connections that opt in via event_deltas; never appears in event history.

    - `type: "event_delta"`

    - `delta: BetaManagedAgentsDeltaContent`

      One fragment of the previewed event. The delta type is named for the previewed event's field it streams into: agent.message events stream content_delta fragments, each a partial element of the content array.

      - `type: "content_delta"`

      - `content: BetaManagedAgentsTextBlock`

        A partial element of the content array at index, typed like the element itself — the same shape the buffered agent.message carries in content.

      - `index: optional number`

        Which entry in the previewed event's content array this fragment lands in. Insert content as that entry when the index is new; append to the existing entry otherwise.

    - `event_id: string`

      The id of the event being previewed. Matches event.id on the corresponding event_start and the buffered event that reconciles the preview.

### Beta Managed Agents Working Directory Error Object

- `BetaManagedAgentsWorkingDirectoryErrorObject object`

  `working_directory` does not exist, and the user the session's tools run as may not create it. A retry cannot clear it: create a new session with another path, or change the sandbox.

  - `type: "working_directory_error"`

  - `message: string`

    Human-readable error description.

  - `path: string or null`

    The session's `working_directory`. Null when it could not be identified.

  - `retry_status: BetaManagedAgentsRetryStatusRetrying or BetaManagedAgentsRetryStatusExhausted or BetaManagedAgentsRetryStatusTerminal`

    What the client should do next. Always `exhausted`. Create a new session with another path, or change the sandbox. This error can end a running turn with the stop reason `retries_exhausted`. If the session is already idle, it keeps its stop reason, and no `session.status_idle` event follows.

    - `BetaManagedAgentsRetryStatusRetrying object`

      The server is retrying automatically. Client should wait; the same error type may fire again as retrying, then once as exhausted when the retry budget runs out.

      - `type: "retrying"`

    - `BetaManagedAgentsRetryStatusExhausted object`

      This turn is dead and the session returns to idle. Client may send a new prompt. User messages that the agent has not yet read stay queued for a later turn. If the session has `async_tools` enabled, it can stay `running` with no time limit. The client can send a new prompt before it goes idle, which can end open tool calls. It can also go idle with `requires_action` if a tool call still waits on the client.

      - `type: "exhausted"`

    - `BetaManagedAgentsRetryStatusTerminal object`

      The session encountered a terminal error and will transition to `terminated` state.

      - `type: "terminal"`