---
title: Events (Amazon Bedrock)
url: https://platform.claude.com/docs/en/api/beta/bedrock/sessions/threads/events
---

# Events (Amazon Bedrock)

## List Session Thread Events

**GET** `/anthropic/v1/sessions/{session_id}/threads/{thread_id}/events`

Lists the thread's events. The result of a built-in tool call can be a `user.tool_result` event or an `agent.tool_result` event, so handle both.

### Path parameters

- `session_id: string`

  Unique identifier of the session the thread belongs to.

- `thread_id: string`

  Thread ID to list events for.

### Query parameters

- `limit: optional number`

  Maximum results per page. Default 1000, maximum 1000.

  format: int32, maximum: 1000

- `page: optional string`

  Opaque pagination cursor from a previous response's `next_page`. Forward-only.

### Headers

- `"anthropic-version": optional string`

  The version of the Claude API you want to use.

  Read more about versioning and our version history [here](https://platform.claude.com/docs/en/api/versioning?sdk=http).

- `"anthropic-beta": optional array of AnthropicBeta`

  This endpoint is in beta: requests must send `managed-agents-2026-04-01` in this header.

  - `string`

  - `"computer-use-2024-10-22"`

  - `"computer-use-2025-01-24"`

  - `"output-128k-2025-02-19"`

  - `"mcp-client-2025-04-04"`

  - `"mcp-client-2025-11-20"`

  - `"dev-full-thinking-2025-05-14"`

  - `"interleaved-thinking-2025-05-14"`

  - `"code-execution-2025-05-22"`

  - `"context-1m-2025-08-07"`

  - `"context-management-2025-06-27"`

  - `"model-context-window-exceeded-2025-08-26"`

  - `"fast-mode-2026-02-01"`

  - `"output-300k-2026-03-24"`

  - `"user-profiles-2026-03-24"`

  - `"user-profiles-2026-08-18"`

  - `"user-profiles-2026-09-04"`

  - `"advisor-tool-2026-03-01"`

  - `"managed-agents-2026-04-01"`

  - `"dreaming-2026-04-21"`

  - `"thinking-token-count-2026-05-13"`

  - `"server-side-fallback-2026-06-01"`

  - `"server-side-fallback-2026-07-01"`

  - `"fallback-credit-2026-06-01"`

  - `"fallback-credit-2026-07-01"`

  - `"agent-memory-2026-07-22"`

  - `"mid-conversation-tool-changes-2026-07-01"`

  - `"compact-2026-01-12"`

  - `"computer-use-2025-11-24"`

  - `"mcp-tunnels-2026-06-22"`

  - `"structured-outputs-2025-11-13"`

  - `"task-budgets-2026-03-13"`

  - `"thinking-display-updates-2026-08-18"`

  - `"mid-conversation-output-config-2026-07-01"`

  - `"thinking-binding-controls-2026-08-01"`

  - `"mid-conversation-system-clear-at-2026-08-21"`

  - `"compact-2026-09-04"`

  - `"inline-tools-2026-09-15"`

  - `"mcp-client-2026-09-15"`

  - `"ce-plugins-2026-09-01"`

  - `"spend-limit-reads-2026-09-26"`

  - `"telemetry-destinations-2026-08-11"`

  - `"webhooks-2026-10-07"`

  - `"admin-user-sign-out-2026-10-08"`

  - `"message-threads-2026-08-12"`

  - `"analytics-usage-cost-2026-08-24"`

  - `"experimental-claude-tag-2026-10-21"`

  - `"admin-ip-allowlist-2026-10-22"`

  - `"ce-claude-code-managed-settings-2026-10-06"`

  - `"ce-connectors-2026-09-16"`

  - `"ce-project-tags-2026-10-09"`

  - `"efs-2026-10-01"`

  - `"google-managed-data-controls-2026-09-01"`

  - `"mcp-client-2026-11-21"`

  - `"platform-efs-attestation-2026-11-05"`

  - `"resumption-2026-10-08"`

  - `"thinking-display-titles-2026-12-01"`

  - `"user-profiles-billing-2026-10-01"`

### Returns

- `data: array of BetaManagedAgentsBedrockSessionEvent`

  Events for the thread, ordered by `processed_at`.

  - `BetaManagedAgentsBedrockUserMessageEvent object`

    A user message event in the session conversation.

    - `type: "user.message"`

    - `id: string`

      Unique identifier for this event.

      pattern: ^sevt_(local_)?01[1-9A-HJ-NP-Za-km-z]{22}$

    - `content: array of BetaManagedAgentsTextBlock or BetaManagedAgentsImageBlock or BetaManagedAgentsDocumentBlock or BetaManagedAgentsRedactedBlock`

      Array of content blocks comprising the user message.

      - `BetaManagedAgentsTextBlock object`

        Regular text content.

        - `type: "text"`

        - `text: string`

          The text content.

          minLength: 1

      - `BetaManagedAgentsImageBlock object`

        Image content specified directly as base64 data or as a reference via a URL.

        - `type: "image"`

        - `source: BetaManagedAgentsBase64ImageSource or BetaManagedAgentsURLImageSource or BetaManagedAgentsFileImageSource`

          The source of the image data.

          - `BetaManagedAgentsBase64ImageSource object`

            Base64-encoded image data.

            - `type: "base64"`

            - `data: string`

              Base64-encoded image data.

              minLength: 1

            - `media_type: string`

              MIME type of the image (e.g., "image/png", "image/jpeg", "image/gif", "image/webp").

              minLength: 1

          - `BetaManagedAgentsURLImageSource object`

            Image referenced by URL.

            - `type: "url"`

            - `url: string`

              URL of the image to fetch.

              minLength: 1

          - `BetaManagedAgentsFileImageSource object`

            Image referenced by file ID.

            - `type: "file"`

            - `file_id: string`

              ID of a previously uploaded file.

              minLength: 1

      - `BetaManagedAgentsDocumentBlock object`

        Document content, either specified directly as base64 data, as text, or as a reference via a URL.

        - `type: "document"`

        - `source: BetaManagedAgentsBase64DocumentSource or BetaManagedAgentsPlainTextDocumentSource or BetaManagedAgentsURLDocumentSource or BetaManagedAgentsFileDocumentSource`

          The source of the document data.

          - `BetaManagedAgentsBase64DocumentSource object`

            Base64-encoded document data.

            - `type: "base64"`

            - `data: string`

              Base64-encoded document data.

              minLength: 1

            - `media_type: string`

              MIME type of the document (e.g., "application/pdf").

              minLength: 1

          - `BetaManagedAgentsPlainTextDocumentSource object`

            Plain text document content.

            - `type: "text"`

            - `data: string`

              The plain text content.

              minLength: 1

            - `media_type: "text/plain"`

              MIME type of the text content. Must be "text/plain".

          - `BetaManagedAgentsURLDocumentSource object`

            Document referenced by URL.

            - `type: "url"`

            - `url: string`

              URL of the document to fetch.

              minLength: 1

          - `BetaManagedAgentsFileDocumentSource object`

            Document referenced by file ID.

            - `type: "file"`

            - `file_id: string`

              ID of a previously uploaded file.

              minLength: 1

        - `context: optional string or null`

          Additional context about the document for the model.

        - `title: optional string or null`

          The title of the document.

      - `BetaManagedAgentsRedactedBlock object`

        Placeholder for content withheld by Anthropic model policy.

        - `type: "redacted"`

    - `sent_by: BetaManagedAgentsCallerIdentity or null`

      The caller that sent this event. Null when no sender was recorded.

      - `BetaManagedAgentsPersonActor object`

        A person who signed in through an identity provider.

        - `type: "person_actor"`

        - `issuer: string`

          The person's identity provider.

          maxLength: 512

        - `subject: string`

          The person's subject at that identity provider.

          maxLength: 1024

      - `BetaManagedAgentsRoleActor object`

        An IAM role.

        - `type: "role_actor"`

        - `arn: string`

          The IAM role's ARN.

          maxLength: 768

        - `role_id: string`

          The IAM role's unique ID.

          maxLength: 128

      - `BetaManagedAgentsIAMUserActor object`

        An IAM user.

        - `type: "iam_user_actor"`

        - `arn: string`

          The IAM user's ARN at the time of the request. Renaming the user changes its ARN and not its ID.

          maxLength: 768

        - `iam_user_id: string`

          The IAM user's unique ID.

          maxLength: 128

      - `BetaManagedAgentsRootUserActor object`

        The root user of an AWS account.

        - `type: "root_user_actor"`

        - `arn: string`

          The root user's ARN.

          maxLength: 768

    - `processed_at: optional string`

      Timestamp when the agent finished processing this message. Omitted while the event is queued.

      format: date-time

  - `BetaManagedAgentsBedrockUserInterruptEvent object`

    An interrupt event that pauses agent execution and returns control to the user.

    - `type: "user.interrupt"`

    - `id: string`

      Unique identifier for this event.

      pattern: ^sevt_(local_)?01[1-9A-HJ-NP-Za-km-z]{22}$

    - `sent_by: BetaManagedAgentsCallerIdentity or null`

      The caller that sent this event. Null when no sender was recorded.

    - `processed_at: optional string`

      Timestamp when the interrupt was processed. Omitted while the event is queued.

      format: date-time

    - `session_thread_id: optional string`

      If absent, interrupts every non-archived thread in a multiagent session (or the primary alone in a single-agent session). If present, interrupts only the named thread.

      pattern: ^sthr_(local_)?01[1-9A-HJ-NP-Za-km-z]{22}$

  - `BetaManagedAgentsBedrockUserToolConfirmationEvent object`

    A tool confirmation event that approves or denies a pending tool execution.

    - `type: "user.tool_confirmation"`

    - `id: string`

      Unique identifier for this event.

      pattern: ^sevt_(local_)?01[1-9A-HJ-NP-Za-km-z]{22}$

    - `result: "allow" or "deny"`

      The confirmation result: 'allow' or 'deny'.

      - `"allow"`

      - `"deny"`

    - `sent_by: BetaManagedAgentsCallerIdentity or null`

      The caller that sent this event. Null when no sender was recorded.

    - `tool_use_id: string`

      The id of the `agent.tool_use`, `agent.mcp_tool_use` or `agent.custom_tool_use` event this confirmation answers. That event has `evaluated_permission` `ask`. A `session.status_idle` event's `stop_reason.event_ids` field can also list the id, but that event can come much later, or never.

      pattern: ^(sevt_|toolu_)[A-Za-z0-9_-]+$

    - `deny_message: optional string`

      Message providing context for a 'deny' decision.

    - `processed_at: optional string`

      Timestamp when the confirmation was processed. Omitted while the event is queued.

      format: date-time

    - `session_thread_id: optional string`

      Set by the server to the subagent thread this confirmation was routed to. Omitted when it was routed to the primary thread.

      pattern: ^sthr_(local_)?01[1-9A-HJ-NP-Za-km-z]{22}$

  - `BetaManagedAgentsBedrockUserCustomToolResultEvent object`

    Event sent by the client providing the result of a custom tool execution.

    - `type: "user.custom_tool_result"`

    - `id: string`

      Unique identifier for this event.

      pattern: ^sevt_(local_)?01[1-9A-HJ-NP-Za-km-z]{22}$

    - `custom_tool_use_id: string`

      The id of the `agent.custom_tool_use` event this result corresponds to. A `session.status_idle` event's `stop_reason.event_ids` field can also list the id, but that event can come much later, or never.

    - `sent_by: BetaManagedAgentsCallerIdentity or null`

      The caller that sent this event. Null when no sender was recorded.

    - `content: optional array of BetaManagedAgentsTextBlock or BetaManagedAgentsImageBlock or BetaManagedAgentsDocumentBlock or BetaManagedAgentsSearchResultBlock`

      The result content returned by the tool.

      - `BetaManagedAgentsTextBlock object`

        Regular text content.

      - `BetaManagedAgentsImageBlock object`

        Image content specified directly as base64 data or as a reference via a URL.

      - `BetaManagedAgentsDocumentBlock object`

        Document content, either specified directly as base64 data, as text, or as a reference via a URL.

      - `BetaManagedAgentsSearchResultBlock object`

        A block containing a web search result.

        - `type: "search_result"`

        - `citations: BetaManagedAgentsSearchResultCitations`

          Citation settings for this search result.

          - `enabled: boolean`

            Whether citations are enabled for this search result.

        - `content: array of BetaManagedAgentsSearchResultContent`

          Array of text content blocks from the search result.

          - `type: "text"`

          - `text: string`

            The text content.

            minLength: 1

        - `source: string`

          The URL source of the search result.

          minLength: 1

        - `title: string`

          The title of the search result.

          minLength: 1

    - `is_error: optional boolean`

      Whether the tool execution resulted in an error.

    - `processed_at: optional string`

      Timestamp when this result was processed. Omitted while the event is queued.

      format: date-time

    - `session_thread_id: optional string`

      Set by the server to the subagent thread this result was routed to. Omitted when it was routed to the primary thread.

      pattern: ^sthr_(local_)?01[1-9A-HJ-NP-Za-km-z]{22}$

  - `BetaManagedAgentsBedrockUserDefineOutcomeEvent object`

    A stored `user.define_outcome` event. It holds the server-generated `outcome_id` that the `span.outcome_evaluation_*` events reference. Amazon Bedrock does not support outcomes: a request that sends this event fails with a 400 error. When the error has details, `error.details.error_code` is `feature_unsupported_on_platform`.

    - `type: "user.define_outcome"`

    - `id: string`

      Unique identifier for this event.

      pattern: ^sevt_(local_)?01[1-9A-HJ-NP-Za-km-z]{22}$

    - `description: string`

      What the agent should produce. Copied from the input event.

    - `max_iterations: number or null`

      Evaluate-then-revise cycles before giving up. Null when the input event set none.

      format: int32

    - `outcome_id: string`

      Server-generated `outc_` ID for this outcome. Referenced by `span.outcome_evaluation_*` events and the session's `outcome_evaluations` list.

      pattern: ^outc_(local_)?01[1-9A-HJ-NP-Za-km-z]{22}$

    - `processed_at: string`

      The arrival time while the outcome waits, then the time the server processed the event.

      format: date-time

    - `rubric: BetaManagedAgentsFileRubric or BetaManagedAgentsTextRubric`

      How to grade the outcome.

      - `BetaManagedAgentsFileRubric object`

        Rubric referenced by a file uploaded via the Files API.

        - `type: "file"`

        - `file_id: string`

          ID of the rubric file.

      - `BetaManagedAgentsTextRubric object`

        Rubric content provided inline as text.

        - `type: "text"`

        - `content: string`

          Rubric content. Plain text or markdown — the grader treats it as freeform text.

    - `sent_by: BetaManagedAgentsCallerIdentity or null`

      The caller that sent this event. Null when no sender was recorded.

  - `BetaManagedAgentsUserToolResultEvent object`

    Event sent by the client providing the result of an agent-toolset tool execution. Only valid on `self_hosted` environments, where sandbox-routed tools are executed by the client rather than the server.

    - `type: "user.tool_result"`

    - `id: string`

      Unique identifier for this event.

    - `tool_use_id: string`

      The id of the `agent.tool_use` event this result corresponds to, which can be found in the last `session.status_idle` [event's](https://platform.claude.com/docs/en/api/beta/sessions/events/list?sdk=http#beta_managed_agents_session_requires_action.event_ids) `stop_reason.event_ids` field. If the session has `async_tools` enabled, the session may never enter the idle state, so watch for `agent.tool_use` events and not session status. Run a call only if its `evaluated_permission` is `allow`, or after a `user.tool_confirmation` allows it.

    - `content: optional array of BetaManagedAgentsTextBlock or BetaManagedAgentsImageBlock or BetaManagedAgentsDocumentBlock or BetaManagedAgentsSearchResultBlock`

      The result content returned by the tool.

      - `BetaManagedAgentsTextBlock object`

        Regular text content.

      - `BetaManagedAgentsImageBlock object`

        Image content specified directly as base64 data or as a reference via a URL.

      - `BetaManagedAgentsDocumentBlock object`

        Document content, either specified directly as base64 data, as text, or as a reference via a URL.

      - `BetaManagedAgentsSearchResultBlock object`

        A block containing a web search result.

    - `is_error: optional boolean or null`

      Whether the tool execution resulted in an error.

    - `processed_at: optional string or null`

      Timestamp when this result was processed.

      format: date-time

    - `session_thread_id: optional string or null`

      Set by the server to the subagent thread this result was routed to. Omitted when it was routed to the primary thread.

  - `BetaManagedAgentsBedrockSystemMessageEvent object`

    A mid-conversation system message event. Carries system-role content that is appended to the session as a `role: "system"` turn.

    - `type: "system.message"`

    - `id: string`

      Unique identifier for this event.

      pattern: ^sevt_(local_)?01[1-9A-HJ-NP-Za-km-z]{22}$

    - `content: array of BetaManagedAgentsSystemContentBlock`

      System content blocks. Text-only.

      - `type: "text"`

      - `text: string`

        The text content.

        minLength: 1

    - `sent_by: BetaManagedAgentsCallerIdentity or null`

      The caller that sent this event. Null when no sender was recorded.

    - `processed_at: optional string`

      Timestamp when this system message was processed. Omitted while the event is queued.

      format: date-time

  - `BetaManagedAgentsAgentCustomToolUseEvent object`

    Event emitted when the agent calls a custom tool. When `evaluated_permission` is present, act on it as soon as this event arrives, without waiting for `session.status_idle`: on `allow`, run the tool and send `user.custom_tool_result`; on `ask`, send `user.tool_confirmation`; on `deny`, do not run the tool. The session stays `running` while it has other work to do, so an idle event for this call can come much later, or never. When `evaluated_permission` is absent, no decision is shown and the server may have refused the call: run it only once a `session.status_idle` lists its id in `stop_reason.event_ids`, even if that takes a long time or never happens. In either case, the server can close a call before the client answers it, for example at an interrupt: a result for this event's id that the client did not send then appears on the thread that made the call. The call is then over: do not start the tool, stop it if it is running, and send nothing more for this id.

    - `type: "agent.custom_tool_use"`

    - `id: string`

      Unique identifier for this event.

    - `input: map[unknown]`

      Input parameters for the tool call.

    - `name: string`

      Name of the custom tool being called.

    - `processed_at: string`

      Timestamp when this tool use was processed.

      format: date-time

    - `evaluated_permission: optional BetaManagedAgentsAgentEvaluatedPermission`

      The server's permission decision for this call. allow: the call waits for the client to run the tool and send `user.custom_tool_result`. ask: the call waits for a `user.tool_confirmation` naming this event's id; if the client allows the call, it then runs the tool and sends `user.custom_tool_result` for the same id, and no new `agent.custom_tool_use` event comes for it. deny: the call is not for the client to run; the server closes it with an error result itself, and any result the client sends for this id has no effect. Can be absent, for example on events recorded before custom tools carried a permission policy. An absent value is not a decision, and the server may have refused the call: run such a call only once a `session.status_idle` lists its id in `stop_reason.event_ids`. If `evaluated_permission` is present, do not wait for an idle event.

      - `"allow"`

      - `"ask"`

      - `"deny"`

    - `evaluation: optional BetaManagedAgentsAgentToolEvaluation`

      Which resolved permission_policy produced evaluated_permission: always_allow, always_ask, or auto (with the server's per-invocation judgement). Absent when evaluated_permission is absent, and when the server refused the call before any policy applied (for example, the tool was removed from the session); such a refusal has evaluated_permission deny.

      - `BetaManagedAgentsAgentToolEvaluationAlwaysAllow object`

        The resolved permission_policy was always_allow; accompanies evaluated_permission "allow".

        - `type: "always_allow"`

      - `BetaManagedAgentsAgentToolEvaluationAlwaysAsk object`

        The resolved permission_policy was always_ask; accompanies evaluated_permission "ask".

        - `type: "always_ask"`

      - `BetaManagedAgentsAgentToolEvaluationAuto object`

        The resolved permission_policy was auto: the server judged this invocation individually.

        - `type: "auto"`

        - `evaluated_permission: BetaManagedAgentsAgentAutoEvaluatedPermission`

          The server's judgement for this invocation.

          - `BetaManagedAgentsAgentAutoEvaluatedPermissionAllow object`

            The server judged the invocation safe to execute without client approval.

            - `type: "allow"`

          - `BetaManagedAgentsAgentAutoEvaluatedPermissionAsk object`

            The server reached no judgement; the invocation is held for client approval.

            - `type: "ask"`

            - `reason_code: string`

              The judgement's grounds in registry-bound terms, for client branching and audit rather than end-user display. Open registry; currently "indeterminate" (no judgement was reached). Clients must tolerate values outside this set.

              maxLength: 64

          - `BetaManagedAgentsAgentAutoEvaluatedPermissionDeny object`

            The server judged the invocation high-risk, or reached no judgement and did not hold it for client approval (for example, because the organization is out of credits or has reached a spend limit): it is not executed, and an error tool result is appended in its place.

            - `type: "deny"`

            - `reason_code: string`

              The judgement's grounds in registry-bound terms. Open registry; currently "high_risk" (judged high-risk; the call does not run) and "indeterminate" (no judgement was reached; the call does not run). Clients must tolerate values outside this set.

              maxLength: 64

    - `session_thread_id: optional string or null`

      When set, this event was cross-posted from a subagent's thread to surface its custom tool use on the primary thread's stream. Empty on the thread's own events. Informational only: the server routes the matching `user.custom_tool_result` by `custom_tool_use_id`, so clients do not send it back.

  - `BetaManagedAgentsAgentMessageEvent object`

    An agent response event in the session conversation.

    - `type: "agent.message"`

    - `id: string`

      Unique identifier for this event.

    - `content: array of BetaManagedAgentsTextBlock or BetaManagedAgentsRedactedBlock`

      Array of text blocks comprising the agent response.

      - `BetaManagedAgentsTextBlock object`

        Regular text content.

      - `BetaManagedAgentsRedactedBlock object`

        Placeholder for content withheld by Anthropic model policy.

    - `processed_at: string`

      Timestamp when this response was generated.

      format: date-time

  - `BetaManagedAgentsAgentThinkingEvent object`

    Indicates the agent is making forward progress via extended thinking. A progress signal, not a content carrier.

    - `type: "agent.thinking"`

    - `id: string`

      Unique identifier for this event.

    - `processed_at: string`

      Timestamp when this thinking was produced.

      format: date-time

  - `BetaManagedAgentsAgentMCPToolUseEvent object`

    Event emitted when the agent invokes a tool provided by an MCP server.

    - `type: "agent.mcp_tool_use"`

    - `id: string`

      Unique identifier for this event.

    - `input: map[unknown]`

      Input parameters for the tool call.

    - `mcp_server_name: string`

      Name of the MCP server providing the tool.

    - `name: string`

      Name of the MCP tool being used.

    - `processed_at: string`

      Timestamp when this event was processed.

      format: date-time

    - `evaluated_permission: optional BetaManagedAgentsAgentEvaluatedPermission`

      The evaluated permission policy for this tool invocation.

    - `evaluation: optional BetaManagedAgentsAgentToolEvaluation`

      Which resolved permission_policy produced evaluated_permission: always_allow, always_ask, or auto (with the server's per-invocation judgement). Absent only when the server refused the call before any policy applied (for example, the named tool is not enabled in the session); such a refusal has evaluated_permission deny. An event recorded before this field existed reads as the arm its evaluated_permission implies (always_allow for allow, always_ask for ask).

    - `session_thread_id: optional string or null`

      When set, this event was cross-posted from a subagent's thread to surface its permission request on the primary thread's stream. Empty on the thread's own events. Informational only: the server routes the matching `user.tool_confirmation` by `tool_use_id`, so clients do not send it back.

  - `BetaManagedAgentsBedrockAgentMCPToolResultEvent object`

    Event representing the result of an MCP tool execution.

    - `type: "agent.mcp_tool_result"`

    - `id: string`

      Unique identifier for this event.

      pattern: ^sevt_(local_)?01[1-9A-HJ-NP-Za-km-z]{22}$

    - `content: array of BetaManagedAgentsTextBlock or BetaManagedAgentsImageBlock or BetaManagedAgentsDocumentBlock or BetaManagedAgentsSearchResultBlock`

      The result content returned by the tool.

      - `BetaManagedAgentsTextBlock object`

        Regular text content.

      - `BetaManagedAgentsImageBlock object`

        Image content specified directly as base64 data or as a reference via a URL.

      - `BetaManagedAgentsDocumentBlock object`

        Document content, either specified directly as base64 data, as text, or as a reference via a URL.

      - `BetaManagedAgentsSearchResultBlock object`

        A block containing a web search result.

    - `is_error: boolean`

      Whether the tool execution resulted in an error.

    - `mcp_tool_use_id: string`

      The id of the `agent.mcp_tool_use` event this result corresponds to.

      pattern: ^sevt_(local_)?01[1-9A-HJ-NP-Za-km-z]{22}$

    - `processed_at: string or null`

      Timestamp when this event was processed. Null while the result is queued.

      format: date-time

  - `BetaManagedAgentsAgentToolUseEvent object`

    Event emitted when the agent invokes a built-in agent tool.

    - `type: "agent.tool_use"`

    - `id: string`

      Unique identifier for this event.

    - `input: map[unknown]`

      Input parameters for the tool call.

    - `name: string`

      Name of the agent tool being used.

    - `processed_at: string`

      Timestamp when this event was processed.

      format: date-time

    - `evaluated_permission: optional BetaManagedAgentsAgentEvaluatedPermission`

      The evaluated permission policy for this tool invocation.

    - `evaluation: optional BetaManagedAgentsAgentToolEvaluation`

      Which resolved permission_policy produced evaluated_permission: always_allow, always_ask, or auto (with the server's per-invocation judgement). Absent only when the server refused the call before any policy applied (for example, the named tool is not enabled in the session); such a refusal has evaluated_permission deny. An event recorded before this field existed reads as the arm its evaluated_permission implies (always_allow for allow, always_ask for ask).

    - `session_thread_id: optional string or null`

      When set, this event was cross-posted from a subagent's thread to surface its permission request on the primary thread's stream. Empty on the thread's own events. Informational only: the server routes the matching `user.tool_confirmation` or `user.tool_result` by `tool_use_id`, so clients do not send it back.

  - `BetaManagedAgentsBedrockAgentToolResultEvent object`

    The result of a tool call that the service ran or ended itself, such as a memory tool call, or a built-in tool call that was interrupted or denied. A call that goes to the sandbox normally gets a `user.tool_result` event instead, even when the sandbox does not start or stops answering. Clients cannot send either event.

    - `type: "agent.tool_result"`

    - `id: string`

      Unique identifier for this event.

      pattern: ^sevt_(local_)?01[1-9A-HJ-NP-Za-km-z]{22}$

    - `content: array of BetaManagedAgentsTextBlock or BetaManagedAgentsImageBlock or BetaManagedAgentsDocumentBlock or BetaManagedAgentsSearchResultBlock`

      The result content returned by the tool.

      - `BetaManagedAgentsTextBlock object`

        Regular text content.

      - `BetaManagedAgentsImageBlock object`

        Image content specified directly as base64 data or as a reference via a URL.

      - `BetaManagedAgentsDocumentBlock object`

        Document content, either specified directly as base64 data, as text, or as a reference via a URL.

      - `BetaManagedAgentsSearchResultBlock object`

        A block containing a web search result.

    - `is_error: boolean`

      Whether the tool execution resulted in an error.

    - `processed_at: string or null`

      Timestamp when this event was processed. Null while the result is queued.

      format: date-time

    - `tool_use_id: string`

      The id of the `agent.tool_use` event this result corresponds to.

      pattern: ^sevt_(local_)?01[1-9A-HJ-NP-Za-km-z]{22}$

  - `BetaManagedAgentsAgentThreadMessageReceivedEvent object`

    Delivery event written to the target thread's input stream when an agent-to-agent message arrives.

    - `type: "agent.thread_message_received"`

    - `id: string`

      Unique identifier for this event.

    - `content: array of BetaManagedAgentsTextBlock or BetaManagedAgentsImageBlock or BetaManagedAgentsDocumentBlock or BetaManagedAgentsRedactedBlock`

      Message content blocks.

      - `BetaManagedAgentsTextBlock object`

        Regular text content.

      - `BetaManagedAgentsImageBlock object`

        Image content specified directly as base64 data or as a reference via a URL.

      - `BetaManagedAgentsDocumentBlock object`

        Document content, either specified directly as base64 data, as text, or as a reference via a URL.

      - `BetaManagedAgentsRedactedBlock object`

        Placeholder for content withheld by Anthropic model policy.

    - `from_session_thread_id: string`

      Public `sthr_` ID of the thread that sent the message.

    - `processed_at: string`

      Timestamp when the message was received.

      format: date-time

    - `from_agent_name: optional string or null`

      Name of the callable agent this message came from. Absent when received from the primary agent.

  - `BetaManagedAgentsAgentThreadMessageSentEvent object`

    Observability event emitted to the sender's output stream when an agent-to-agent message is sent.

    - `type: "agent.thread_message_sent"`

    - `id: string`

      Unique identifier for this event.

    - `content: array of BetaManagedAgentsTextBlock or BetaManagedAgentsImageBlock or BetaManagedAgentsDocumentBlock or BetaManagedAgentsRedactedBlock`

      Message content blocks.

      - `BetaManagedAgentsTextBlock object`

        Regular text content.

      - `BetaManagedAgentsImageBlock object`

        Image content specified directly as base64 data or as a reference via a URL.

      - `BetaManagedAgentsDocumentBlock object`

        Document content, either specified directly as base64 data, as text, or as a reference via a URL.

      - `BetaManagedAgentsRedactedBlock object`

        Placeholder for content withheld by Anthropic model policy.

    - `processed_at: string`

      Timestamp when the message was sent.

      format: date-time

    - `to_session_thread_id: string`

      Public `sthr_` ID of the thread the message was sent to.

    - `to_agent_name: optional string or null`

      Name of the callable agent this message was sent to. Absent when sent to the primary agent.

  - `BetaManagedAgentsAgentThreadContextCompactedEvent object`

    Indicates that context compaction (summarization) occurred during the session.

    - `type: "agent.thread_context_compacted"`

    - `id: string`

      Unique identifier for this event.

    - `processed_at: string`

      Timestamp when compaction was processed.

      format: date-time

  - `BetaManagedAgentsBedrockSessionErrorEvent object`

    An error event indicating a problem occurred during session execution.

    - `type: "session.error"`

    - `id: string`

      Unique identifier for this event.

      pattern: ^sevt_(local_)?01[1-9A-HJ-NP-Za-km-z]{22}$

    - `error: BetaManagedAgentsUnknownErrorObject or BetaManagedAgentsModelOverloadedErrorObject or BetaManagedAgentsModelRateLimitedErrorObject or 11 more`

      - `BetaManagedAgentsUnknownErrorObject object`

        An unknown or unexpected error occurred during session execution. A fallback variant; clients that don't recognize a new error code can match on `retry_status` and `message` alone.

        - `type: "unknown_error"`

        - `message: string`

          Human-readable error description.

        - `retry_status: BetaManagedAgentsRetryStatusRetrying or BetaManagedAgentsRetryStatusExhausted or BetaManagedAgentsRetryStatusTerminal`

          What the client should do next.

          - `BetaManagedAgentsRetryStatusRetrying object`

            The server is retrying automatically. Client should wait; the same error type may fire again as retrying, then once as exhausted when the retry budget runs out.

            - `type: "retrying"`

          - `BetaManagedAgentsRetryStatusExhausted object`

            This turn is dead and the session returns to idle. Client may send a new prompt. User messages that the agent has not yet read stay queued for a later turn. If the session has `async_tools` enabled, it can stay `running` with no time limit. The client can send a new prompt before it goes idle, which can end open tool calls. It can also go idle with `requires_action` if a tool call still waits on the client.

            - `type: "exhausted"`

          - `BetaManagedAgentsRetryStatusTerminal object`

            The session encountered a terminal error and will transition to `terminated` state.

            - `type: "terminal"`

      - `BetaManagedAgentsModelOverloadedErrorObject object`

        The model is currently overloaded. Emitted after automatic retries are exhausted.

        - `type: "model_overloaded_error"`

        - `message: string`

          Human-readable error description.

        - `retry_status: BetaManagedAgentsRetryStatusRetrying or BetaManagedAgentsRetryStatusExhausted or BetaManagedAgentsRetryStatusTerminal`

          What the client should do next.

          - `BetaManagedAgentsRetryStatusRetrying object`

            The server is retrying automatically. Client should wait; the same error type may fire again as retrying, then once as exhausted when the retry budget runs out.

          - `BetaManagedAgentsRetryStatusExhausted object`

            This turn is dead and the session returns to idle. Client may send a new prompt. User messages that the agent has not yet read stay queued for a later turn. If the session has `async_tools` enabled, it can stay `running` with no time limit. The client can send a new prompt before it goes idle, which can end open tool calls. It can also go idle with `requires_action` if a tool call still waits on the client.

          - `BetaManagedAgentsRetryStatusTerminal object`

            The session encountered a terminal error and will transition to `terminated` state.

      - `BetaManagedAgentsModelRateLimitedErrorObject object`

        The model request was rate-limited.

        - `type: "model_rate_limited_error"`

        - `message: string`

          Human-readable error description.

        - `retry_status: BetaManagedAgentsRetryStatusRetrying or BetaManagedAgentsRetryStatusExhausted or BetaManagedAgentsRetryStatusTerminal`

          What the client should do next.

          - `BetaManagedAgentsRetryStatusRetrying object`

            The server is retrying automatically. Client should wait; the same error type may fire again as retrying, then once as exhausted when the retry budget runs out.

          - `BetaManagedAgentsRetryStatusExhausted object`

            This turn is dead and the session returns to idle. Client may send a new prompt. User messages that the agent has not yet read stay queued for a later turn. If the session has `async_tools` enabled, it can stay `running` with no time limit. The client can send a new prompt before it goes idle, which can end open tool calls. It can also go idle with `requires_action` if a tool call still waits on the client.

          - `BetaManagedAgentsRetryStatusTerminal object`

            The session encountered a terminal error and will transition to `terminated` state.

      - `BetaManagedAgentsModelRequestFailedErrorObject object`

        A model request failed for a reason other than overload or rate-limiting.

        - `type: "model_request_failed_error"`

        - `message: string`

          Human-readable error description.

        - `retry_status: BetaManagedAgentsRetryStatusRetrying or BetaManagedAgentsRetryStatusExhausted or BetaManagedAgentsRetryStatusTerminal`

          What the client should do next.

          - `BetaManagedAgentsRetryStatusRetrying object`

            The server is retrying automatically. Client should wait; the same error type may fire again as retrying, then once as exhausted when the retry budget runs out.

          - `BetaManagedAgentsRetryStatusExhausted object`

            This turn is dead and the session returns to idle. Client may send a new prompt. User messages that the agent has not yet read stay queued for a later turn. If the session has `async_tools` enabled, it can stay `running` with no time limit. The client can send a new prompt before it goes idle, which can end open tool calls. It can also go idle with `requires_action` if a tool call still waits on the client.

          - `BetaManagedAgentsRetryStatusTerminal object`

            The session encountered a terminal error and will transition to `terminated` state.

      - `BetaManagedAgentsMCPConnectionFailedErrorObject object`

        Failed to connect to an MCP server.

        - `type: "mcp_connection_failed_error"`

        - `mcp_server_name: string`

          Name of the MCP server that failed to connect.

        - `message: string`

          Human-readable error description.

        - `retry_status: BetaManagedAgentsRetryStatusRetrying or BetaManagedAgentsRetryStatusExhausted or BetaManagedAgentsRetryStatusTerminal`

          What the client should do next.

          - `BetaManagedAgentsRetryStatusRetrying object`

            The server is retrying automatically. Client should wait; the same error type may fire again as retrying, then once as exhausted when the retry budget runs out.

          - `BetaManagedAgentsRetryStatusExhausted object`

            This turn is dead and the session returns to idle. Client may send a new prompt. User messages that the agent has not yet read stay queued for a later turn. If the session has `async_tools` enabled, it can stay `running` with no time limit. The client can send a new prompt before it goes idle, which can end open tool calls. It can also go idle with `requires_action` if a tool call still waits on the client.

          - `BetaManagedAgentsRetryStatusTerminal object`

            The session encountered a terminal error and will transition to `terminated` state.

      - `BetaManagedAgentsMCPAuthenticationFailedErrorObject object`

        Authentication to an MCP server failed.

        - `type: "mcp_authentication_failed_error"`

        - `mcp_server_name: string`

          Name of the MCP server that failed authentication.

        - `message: string`

          Human-readable error description.

        - `retry_status: BetaManagedAgentsRetryStatusRetrying or BetaManagedAgentsRetryStatusExhausted or BetaManagedAgentsRetryStatusTerminal`

          What the client should do next.

          - `BetaManagedAgentsRetryStatusRetrying object`

            The server is retrying automatically. Client should wait; the same error type may fire again as retrying, then once as exhausted when the retry budget runs out.

          - `BetaManagedAgentsRetryStatusExhausted object`

            This turn is dead and the session returns to idle. Client may send a new prompt. User messages that the agent has not yet read stay queued for a later turn. If the session has `async_tools` enabled, it can stay `running` with no time limit. The client can send a new prompt before it goes idle, which can end open tool calls. It can also go idle with `requires_action` if a tool call still waits on the client.

          - `BetaManagedAgentsRetryStatusTerminal object`

            The session encountered a terminal error and will transition to `terminated` state.

      - `BetaManagedAgentsToolUseLimitReachedErrorObject object`

        The turn stopped at one of two limits on tool use, not because a request failed. One limit is on tool-use rounds (one model response that calls tools, plus running those tools, is one round). The other is on model responses in a row that each request a single tool call and are cut off by the model's output or context limit before the call is complete. None of those calls runs. `message` states the limit that applied. The thread goes idle with `stop_reason: retries_exhausted` (a child thread then terminates); the next `user.message` starts a new turn. If the session has `async_tools` enabled, the thread can stay `running` first. It can also go idle with `requires_action`, without terminating, if a tool call still waits on the client.

        - `type: "tool_use_limit_reached_error"`

        - `message: string`

          Human-readable error description.

        - `retry_status: BetaManagedAgentsRetryStatusRetrying or BetaManagedAgentsRetryStatusExhausted or BetaManagedAgentsRetryStatusTerminal`

          What the client should do next.

          - `BetaManagedAgentsRetryStatusRetrying object`

            The server is retrying automatically. Client should wait; the same error type may fire again as retrying, then once as exhausted when the retry budget runs out.

          - `BetaManagedAgentsRetryStatusExhausted object`

            This turn is dead and the session returns to idle. Client may send a new prompt. User messages that the agent has not yet read stay queued for a later turn. If the session has `async_tools` enabled, it can stay `running` with no time limit. The client can send a new prompt before it goes idle, which can end open tool calls. It can also go idle with `requires_action` if a tool call still waits on the client.

          - `BetaManagedAgentsRetryStatusTerminal object`

            The session encountered a terminal error and will transition to `terminated` state.

      - `BetaManagedAgentsCompactionLimitReachedErrorObject object`

        The turn stopped because the context was compacted the maximum number of times in a row without the model producing a message or a tool call, not because a request failed. The thread goes idle with `stop_reason: retries_exhausted` (a child thread then terminates); the next `user.message` starts a new turn. If the session has `async_tools` enabled, the thread can stay `running` first. It can also go idle with `requires_action`, without terminating, if a tool call still waits on the client.

        - `type: "compaction_limit_reached_error"`

        - `message: string`

          Human-readable error description.

        - `retry_status: BetaManagedAgentsRetryStatusRetrying or BetaManagedAgentsRetryStatusExhausted or BetaManagedAgentsRetryStatusTerminal`

          What the client should do next.

          - `BetaManagedAgentsRetryStatusRetrying object`

            The server is retrying automatically. Client should wait; the same error type may fire again as retrying, then once as exhausted when the retry budget runs out.

          - `BetaManagedAgentsRetryStatusExhausted object`

            This turn is dead and the session returns to idle. Client may send a new prompt. User messages that the agent has not yet read stay queued for a later turn. If the session has `async_tools` enabled, it can stay `running` with no time limit. The client can send a new prompt before it goes idle, which can end open tool calls. It can also go idle with `requires_action` if a tool call still waits on the client.

          - `BetaManagedAgentsRetryStatusTerminal object`

            The session encountered a terminal error and will transition to `terminated` state.

      - `BetaManagedAgentsS3AccessDeniedErrorObject object`

        S3 refused the sandbox's execution role, or the bucket does not belong to the account that created the session. No tool runs in the sandbox until it starts successfully.

        - `type: "s3_access_denied_error"`

        - `message: string`

          Human-readable error description.

        - `path: string or null`

          The `mount_path` of the entry that failed. Null when it could not be identified.

        - `retry_status: BetaManagedAgentsRetryStatusRetrying or BetaManagedAgentsRetryStatusExhausted or BetaManagedAgentsRetryStatusTerminal`

          What the client should do next. Always `exhausted`. Fix the cause before trying again. This error can end a running turn with the stop reason `retries_exhausted`. To retry, send a new message, which tries the mounts and copies again. Messages the session already accepted are kept, so do not send them again. If the session is already idle, it keeps its stop reason, and no `session.status_idle` event follows.

          - `BetaManagedAgentsRetryStatusRetrying object`

            The server is retrying automatically. Client should wait; the same error type may fire again as retrying, then once as exhausted when the retry budget runs out.

          - `BetaManagedAgentsRetryStatusExhausted object`

            This turn is dead and the session returns to idle. Client may send a new prompt. User messages that the agent has not yet read stay queued for a later turn. If the session has `async_tools` enabled, it can stay `running` with no time limit. The client can send a new prompt before it goes idle, which can end open tool calls. It can also go idle with `requires_action` if a tool call still waits on the client.

          - `BetaManagedAgentsRetryStatusTerminal object`

            The session encountered a terminal error and will transition to `terminated` state.

      - `BetaManagedAgentsS3NotFoundErrorObject object`

        The bucket of a mount, or the object of a copy, does not exist. No tool runs in the sandbox until it starts successfully.

        - `type: "s3_not_found_error"`

        - `message: string`

          Human-readable error description.

        - `path: string or null`

          The `mount_path` of the entry that failed. Null when it could not be identified.

        - `retry_status: BetaManagedAgentsRetryStatusRetrying or BetaManagedAgentsRetryStatusExhausted or BetaManagedAgentsRetryStatusTerminal`

          What the client should do next. Always `exhausted`. Fix the cause before trying again. This error can end a running turn with the stop reason `retries_exhausted`. To retry, send a new message, which tries the mounts and copies again. Messages the session already accepted are kept, so do not send them again. If the session is already idle, it keeps its stop reason, and no `session.status_idle` event follows.

          - `BetaManagedAgentsRetryStatusRetrying object`

            The server is retrying automatically. Client should wait; the same error type may fire again as retrying, then once as exhausted when the retry budget runs out.

          - `BetaManagedAgentsRetryStatusExhausted object`

            This turn is dead and the session returns to idle. Client may send a new prompt. User messages that the agent has not yet read stay queued for a later turn. If the session has `async_tools` enabled, it can stay `running` with no time limit. The client can send a new prompt before it goes idle, which can end open tool calls. It can also go idle with `requires_action` if a tool call still waits on the client.

          - `BetaManagedAgentsRetryStatusTerminal object`

            The session encountered a terminal error and will transition to `terminated` state.

      - `BetaManagedAgentsS3MountErrorObject object`

        A mount failed, and no more specific error type describes the cause. It can also be sent, with a null `path`, when the sandbox is not ready in time. No tool runs in the sandbox until it starts successfully.

        - `type: "s3_mount_error"`

        - `message: string`

          Human-readable error description.

        - `path: string or null`

          The `mount_path` of the entry that failed. Null when it could not be identified.

        - `retry_status: BetaManagedAgentsRetryStatusRetrying or BetaManagedAgentsRetryStatusExhausted or BetaManagedAgentsRetryStatusTerminal`

          What the client should do next. Always `exhausted`. Fix the cause, if there is one, before trying again. This error can end a running turn with the stop reason `retries_exhausted`. To retry, send a new message, which tries the mounts and copies again. Messages the session already accepted are kept, so do not send them again. If the session is already idle, it keeps its stop reason, and no `session.status_idle` event follows. If the sandbox stopped while a tool call was running and the retry fails too, create a new session.

          - `BetaManagedAgentsRetryStatusRetrying object`

            The server is retrying automatically. Client should wait; the same error type may fire again as retrying, then once as exhausted when the retry budget runs out.

          - `BetaManagedAgentsRetryStatusExhausted object`

            This turn is dead and the session returns to idle. Client may send a new prompt. User messages that the agent has not yet read stay queued for a later turn. If the session has `async_tools` enabled, it can stay `running` with no time limit. The client can send a new prompt before it goes idle, which can end open tool calls. It can also go idle with `requires_action` if a tool call still waits on the client.

          - `BetaManagedAgentsRetryStatusTerminal object`

            The session encountered a terminal error and will transition to `terminated` state.

      - `BetaManagedAgentsS3CopyErrorObject object`

        A copy failed, and no more specific error type describes the cause. An object over the `s3_object` size limits is one such cause. No tool runs in the sandbox until it starts successfully.

        - `type: "s3_copy_error"`

        - `message: string`

          Human-readable error description.

        - `path: string or null`

          The `mount_path` of the entry that failed. Null when it could not be identified.

        - `retry_status: BetaManagedAgentsRetryStatusRetrying or BetaManagedAgentsRetryStatusExhausted or BetaManagedAgentsRetryStatusTerminal`

          What the client should do next. Always `exhausted`. Fix the cause before trying again. This error can end a running turn with the stop reason `retries_exhausted`. To retry, send a new message, which tries the mounts and copies again. Messages the session already accepted are kept, so do not send them again. If the session is already idle, it keeps its stop reason, and no `session.status_idle` event follows.

          - `BetaManagedAgentsRetryStatusRetrying object`

            The server is retrying automatically. Client should wait; the same error type may fire again as retrying, then once as exhausted when the retry budget runs out.

          - `BetaManagedAgentsRetryStatusExhausted object`

            This turn is dead and the session returns to idle. Client may send a new prompt. User messages that the agent has not yet read stay queued for a later turn. If the session has `async_tools` enabled, it can stay `running` with no time limit. The client can send a new prompt before it goes idle, which can end open tool calls. It can also go idle with `requires_action` if a tool call still waits on the client.

          - `BetaManagedAgentsRetryStatusTerminal object`

            The session encountered a terminal error and will transition to `terminated` state.

      - `BetaManagedAgentsMountPathConflictErrorObject object`

        The `mount_path` of an `s3_mount` or `s3_object` is at, above, or under a mount the sandbox already holds. An `s3_object` under storage kept for this session alone, such as AgentCore session storage, is not a conflict. A retry cannot clear the conflict: create a new session with another path, or change the sandbox.

        - `type: "mount_path_conflict_error"`

        - `message: string`

          Human-readable error description.

        - `path: string or null`

          The `mount_path` of the entry that failed. Null when it could not be identified.

        - `retry_status: BetaManagedAgentsRetryStatusRetrying or BetaManagedAgentsRetryStatusExhausted or BetaManagedAgentsRetryStatusTerminal`

          What the client should do next. Always `exhausted`. Create a new session with another path, or change the sandbox. This error can end a running turn with the stop reason `retries_exhausted`. If the session is already idle, it keeps its stop reason, and no `session.status_idle` event follows.

          - `BetaManagedAgentsRetryStatusRetrying object`

            The server is retrying automatically. Client should wait; the same error type may fire again as retrying, then once as exhausted when the retry budget runs out.

          - `BetaManagedAgentsRetryStatusExhausted object`

            This turn is dead and the session returns to idle. Client may send a new prompt. User messages that the agent has not yet read stay queued for a later turn. If the session has `async_tools` enabled, it can stay `running` with no time limit. The client can send a new prompt before it goes idle, which can end open tool calls. It can also go idle with `requires_action` if a tool call still waits on the client.

          - `BetaManagedAgentsRetryStatusTerminal object`

            The session encountered a terminal error and will transition to `terminated` state.

      - `BetaManagedAgentsWorkingDirectoryErrorObject object`

        `working_directory` does not exist, and the user the session's tools run as may not create it. A retry cannot clear it: create a new session with another path, or change the sandbox.

        - `type: "working_directory_error"`

        - `message: string`

          Human-readable error description.

        - `path: string or null`

          The session's `working_directory`. Null when it could not be identified.

        - `retry_status: BetaManagedAgentsRetryStatusRetrying or BetaManagedAgentsRetryStatusExhausted or BetaManagedAgentsRetryStatusTerminal`

          What the client should do next. Always `exhausted`. Create a new session with another path, or change the sandbox. This error can end a running turn with the stop reason `retries_exhausted`. If the session is already idle, it keeps its stop reason, and no `session.status_idle` event follows.

          - `BetaManagedAgentsRetryStatusRetrying object`

            The server is retrying automatically. Client should wait; the same error type may fire again as retrying, then once as exhausted when the retry budget runs out.

          - `BetaManagedAgentsRetryStatusExhausted object`

            This turn is dead and the session returns to idle. Client may send a new prompt. User messages that the agent has not yet read stay queued for a later turn. If the session has `async_tools` enabled, it can stay `running` with no time limit. The client can send a new prompt before it goes idle, which can end open tool calls. It can also go idle with `requires_action` if a tool call still waits on the client.

          - `BetaManagedAgentsRetryStatusTerminal object`

            The session encountered a terminal error and will transition to `terminated` state.

    - `processed_at: string`

      Timestamp when the error occurred.

      format: date-time

  - `BetaManagedAgentsSessionStatusRescheduledEvent object`

    Indicates the session is recovering from an error state and is rescheduled for execution.

    - `type: "session.status_rescheduled"`

    - `id: string`

      Unique identifier for this event.

    - `processed_at: string`

      Timestamp of status change.

      format: date-time

  - `BetaManagedAgentsSessionStatusRunningEvent object`

    Indicates the session is actively running and the agent is working.

    - `type: "session.status_running"`

    - `id: string`

      Unique identifier for this event.

    - `processed_at: string`

      Timestamp of status change.

      format: date-time

  - `BetaManagedAgentsSessionStatusIdleEvent object`

    Indicates the agent has paused and is awaiting user input.

    - `type: "session.status_idle"`

    - `id: string`

      Unique identifier for this event.

    - `processed_at: string`

      Timestamp of status change.

      format: date-time

    - `stop_details: BetaManagedAgentsSessionRefusalStopDetails or null`

      Structured information about why the session stopped. `null` when there is nothing more to report.

      - `type: "refusal"`

      - `category: "cyber" or "bio" or "frontier_llm" or 3 more or null`

        The policy category that triggered the refusal, or `null` when there is no named category. New values can be added over time.

        - `"cyber"`

        - `"bio"`

        - `"frontier_llm"`

        - `"reasoning_extraction"`

        - `"general_harms"`

        - `"cryptanalysis"`

      - `explanation: string or null`

        Human-readable explanation of the refusal, or `null` when none is available. The wording can change, so do not parse it.

    - `stop_reason: BetaManagedAgentsSessionEndTurn or BetaManagedAgentsSessionRequiresAction or BetaManagedAgentsSessionRetriesExhausted or 2 more`

      - `BetaManagedAgentsSessionEndTurn object`

        The agent completed its turn naturally and is ready for the next user message.

        - `type: "end_turn"`

      - `BetaManagedAgentsSessionRequiresAction object`

        The agent is idle waiting on one or more blocking user-input events (tool confirmation, custom tool result, etc.). Resolving all of them transitions the session back to running. If the session has `async_tools` enabled, it can also go back to running after some of them are resolved, after an accepted `user.message`, or with no input from the client.

        - `type: "requires_action"`

        - `event_ids: array of string`

          The ids of events the agent is blocked on. Resolving fewer than all re-emits `session.status_idle` with the remainder. If the session has `async_tools` enabled, it can go to `running` first, and the next idle event can list other ids. Several idle events can list the same id, so execute each call only once.

      - `BetaManagedAgentsSessionRetriesExhausted object`

        The turn ended because repeated errors exhausted the retry budget or an error escalated to `retry_status: 'exhausted'`.

        - `type: "retries_exhausted"`

      - `BetaManagedAgentsSessionBudgetReached object`

        The agent stopped because the session's tracked list cost reached its budget, or because its usage includes a model with no list price (which the budget cannot measure). Raise the budget to continue — or, if raising is rejected because a model has no list price, remove the budget.

        - `type: "budget_reached"`

      - `BetaManagedAgentsSessionRefusal object`

        The turn ended because the model's response was refused, for example by a safety classifier.

        - `type: "refusal"`

  - `BetaManagedAgentsSessionStatusTerminatedEvent object`

    Indicates the session has terminated, either due to an error or completion.

    - `type: "session.status_terminated"`

    - `id: string`

      Unique identifier for this event.

    - `processed_at: string`

      Timestamp of status change.

      format: date-time

  - `BetaManagedAgentsSessionThreadCreatedEvent object`

    Emitted when a child thread is created. Written to the parent thread's output stream so clients observing the session see child creation.

    - `type: "session.thread_created"`

    - `id: string`

      Unique identifier for this event.

    - `agent_name: string`

      Name of the callable agent the thread runs.

    - `processed_at: string`

      Timestamp when the thread was created.

      format: date-time

    - `session_thread_id: string`

      Public `sthr_` ID of the newly created thread.

    - `workflow_run_id: string or null`

      Identifier of the workflow run that created the thread, or `null` for any other thread.

  - `BetaManagedAgentsSessionThreadStatusRunningEvent object`

    A session thread has begun executing. Emitted on the thread's own stream and cross-posted to the primary stream for child threads.

    - `type: "session.thread_status_running"`

    - `id: string`

      Unique identifier for this event.

    - `agent_name: string`

      Name of the agent the thread runs.

    - `processed_at: string`

      Timestamp of the status transition.

      format: date-time

    - `session_thread_id: string`

      Public sthr_ ID of the thread that started running.

  - `BetaManagedAgentsSessionThreadStatusIdleEvent object`

    A session thread has yielded and is awaiting input. Emitted on the thread's own stream and cross-posted to the primary stream for child threads.

    - `type: "session.thread_status_idle"`

    - `id: string`

      Unique identifier for this event.

    - `agent_name: string`

      Name of the agent the thread runs.

    - `processed_at: string`

      Timestamp of the status transition.

      format: date-time

    - `session_thread_id: string`

      Public sthr_ ID of the thread that went idle.

    - `stop_details: BetaManagedAgentsSessionRefusalStopDetails or null`

      Structured information about why the thread stopped. `null` when there is nothing more to report.

    - `stop_reason: BetaManagedAgentsSessionEndTurn or BetaManagedAgentsSessionRequiresAction or BetaManagedAgentsSessionRetriesExhausted or 2 more`

      - `BetaManagedAgentsSessionEndTurn object`

        The agent completed its turn naturally and is ready for the next user message.

      - `BetaManagedAgentsSessionRequiresAction object`

        The agent is idle waiting on one or more blocking user-input events (tool confirmation, custom tool result, etc.). Resolving all of them transitions the session back to running. If the session has `async_tools` enabled, it can also go back to running after some of them are resolved, after an accepted `user.message`, or with no input from the client.

      - `BetaManagedAgentsSessionRetriesExhausted object`

        The turn ended because repeated errors exhausted the retry budget or an error escalated to `retry_status: 'exhausted'`.

      - `BetaManagedAgentsSessionBudgetReached object`

        The agent stopped because the session's tracked list cost reached its budget, or because its usage includes a model with no list price (which the budget cannot measure). Raise the budget to continue — or, if raising is rejected because a model has no list price, remove the budget.

      - `BetaManagedAgentsSessionRefusal object`

        The turn ended because the model's response was refused, for example by a safety classifier.

  - `BetaManagedAgentsSessionThreadStatusTerminatedEvent object`

    A session thread has terminated and will accept no further input. Emitted on the thread's own stream and cross-posted to the primary stream for child threads.

    - `type: "session.thread_status_terminated"`

    - `id: string`

      Unique identifier for this event.

    - `agent_name: string`

      Name of the agent the thread runs.

    - `processed_at: string`

      Timestamp of the status transition.

      format: date-time

    - `session_thread_id: string`

      Public sthr_ ID of the thread that terminated.

  - `BetaManagedAgentsSessionThreadStatusRescheduledEvent object`

    A session thread hit a transient error and is retrying automatically. Emitted on the thread's own stream and cross-posted to the primary stream for child threads.

    - `type: "session.thread_status_rescheduled"`

    - `id: string`

      Unique identifier for this event.

    - `agent_name: string`

      Name of the agent the thread runs.

    - `processed_at: string`

      Timestamp of the status transition.

      format: date-time

    - `session_thread_id: string`

      Public sthr_ ID of the thread that is retrying.

  - `BetaManagedAgentsBedrockSessionUpdatedEvent object`

    Emitted when a session update changed at least one field. The new configuration applies from the next turn.

    - `type: "session.updated"`

    - `id: string`

      Unique identifier for this event.

      pattern: ^sevt_(local_)?01[1-9A-HJ-NP-Za-km-z]{22}$

    - `processed_at: string`

      Timestamp when the update was applied.

      format: date-time

    - `sent_by: BetaManagedAgentsCallerIdentity or null`

      The caller that made the update. Null when none was recorded.

    - `agent: optional BetaManagedAgentsBedrockSessionAgent`

      The session's effective agent configuration after the update. Present only when the update changed `agent` (tools or mcp_servers); when present it is the full materialised snapshot, not a diff.

      - `type: "agent"`

      - `id: string`

        Unique identifier of the agent.

      - `description: string or null`

        Description of what the agent does. Null if unset.

      - `mcp_servers: array of BetaManagedAgentsGatewayMCPServer`

        MCP servers the agent connects to.

        - `BetaManagedAgentsAWSAgentCoreGatewayMCPServer object`

          MCP server connection through an Amazon Bedrock AgentCore gateway as returned in API responses.

          - `type: "aws_agentcore_gateway"`

          - `gateway_arn: string`

            ARN of the gateway.

          - `name: string`

            Unique name of this server, referenced by mcp_toolset configurations.

      - `model: BetaManagedAgentsModelConfig`

        Model the agent uses.

        - `id: BetaManagedAgentsModel`

          The model that will power your agent.

          See [models](https://docs.anthropic.com/en/docs/models-overview) for additional details and options.

          - `"claude-opus-5-6"`

            Powerful intelligence for coding, knowledge work, and long-running agents

          - `"claude-sonnet-5-6"`

            Efficient model for coding and agents

          - `"claude-fable-5-2"`

            Built for the most ambitious work in coding, enterprise workflows, and the sciences

          - `"claude-haiku-5-5"`

            Fastest model for high-volume, real-time tasks

          - `"claude-sonnet-5-5"`

            Efficient model for coding and agents

          - `"claude-opus-5-5"`

            Powerful intelligence for coding, knowledge work, and long-running agents

          - `"claude-fable-5-1"`

            Frontier intelligence for ambitious tasks across coding, scientific discovery, and enterprise workflows

          - `"claude-sonnet-5"`

            Efficient model for coding and agents

          - `"claude-fable-5"`

            Next generation of intelligence for the hardest knowledge work and coding problems

          - `"claude-opus-5"`

            Powerful intelligence for long-running agents and coding

          - `"claude-opus-4-8"`

            Powerful intelligence for long-running agents and coding

          - `"claude-opus-4-7"`

            Powerful intelligence for long-running agents and coding

          - `"claude-opus-4-6"`

            Powerful intelligence for long-running agents and coding

          - `"claude-sonnet-4-6"`

            Best combination of speed and intelligence

          - `"claude-haiku-4-5"`

          - `"claude-haiku-4-5-20251001"`

          - `"claude-opus-4-5"`

            **Deprecated**: Will reach end-of-life on January 22, 2027. Please migrate to claude-opus-5-5. Visit https://docs.anthropic.com/en/docs/resources/model-deprecations for more information.

            Powerful intelligence for long-running agents and coding

          - `"claude-opus-4-5-20251101"`

            **Deprecated**: Will reach end-of-life on January 22, 2027. Please migrate to claude-opus-5-5. Visit https://docs.anthropic.com/en/docs/resources/model-deprecations for more information.

            Powerful intelligence for long-running agents and coding

          - `string`

        - `effort: optional BetaManagedAgentsEffortLow or BetaManagedAgentsEffortMedium or BetaManagedAgentsEffortHigh or 2 more`

          How hard Claude works on each inference call. One of `low`, `medium`, `high`, `xhigh`, `max`. Always present; resolved to the per-model default at save time when not supplied.

          - `BetaManagedAgentsEffortLow object`

            Low effort. Favors latency over reasoning depth.

            - `type: "low"`

          - `BetaManagedAgentsEffortMedium object`

            Medium effort. Balances latency and reasoning depth.

            - `type: "medium"`

          - `BetaManagedAgentsEffortHigh object`

            High effort. Favors reasoning depth.

            - `type: "high"`

          - `BetaManagedAgentsEffortXHigh object`

            Extra-high effort. Not all models accept this level.

            - `type: "xhigh"`

          - `BetaManagedAgentsEffortMax object`

            Maximum effort. Favors reasoning depth over latency.

            - `type: "max"`

        - `inference_geo: optional string`

          Geographic region for model inference. When unset, requests fall through to the workspace's default_inference_geo.

        - `speed: optional "standard" or "fast"`

          Inference speed mode. `fast` provides significantly faster output token generation at premium pricing. Defaults to `standard`. Not all models support `fast`; invalid combinations are rejected at create time.

          - `"standard"`

          - `"fast"`

      - `multiagent: BetaManagedAgentsBedrockSessionMultiagent or null`

        Resolved multiagent orchestration configuration. Null when the agent is single-threaded.

        - `BetaManagedAgentsBedrockSessionMultiagentCoordinator object`

          Resolved coordinator topology with full agent definitions for each roster member.

          - `type: "coordinator"`

          - `agents: array of BetaManagedAgentsBedrockSessionRosterEntry`

            Full `agent` definitions the coordinator may spawn as session threads.

            - `BetaManagedAgentsBedrockSessionThreadAgent object`

              Resolved `agent` definition for a single `session_thread` on Amazon Bedrock. Snapshot of the agent at thread creation time. The multiagent roster is not repeated here; read it from the session's `agent`.

              - `type: "agent"`

              - `id: string`

                Unique identifier of the agent.

              - `description: string or null`

                Description of what the agent does. Null if unset.

              - `mcp_servers: array of BetaManagedAgentsGatewayMCPServer`

                MCP servers the agent connects to.

                - `BetaManagedAgentsAWSAgentCoreGatewayMCPServer object`

                  MCP server connection through an Amazon Bedrock AgentCore gateway as returned in API responses.

              - `model: BetaManagedAgentsModelConfig`

                Model the agent uses.

              - `name: string`

                Human-readable name of the agent.

              - `skills: array of BetaManagedAgentsSandboxSkill`

                Folders of skills available to the agent, with `{session_id}` filled in.

                - `BetaManagedAgentsSandboxPathSkill object`

                  A folder in the session's sandbox that contains skills, as returned in API responses.

                  - `type: "sandbox_path"`

                  - `path: string`

                    Absolute path of the folder.

                - `BetaManagedAgentsS3MountSkill object`

                  An S3 folder that contains skills, as returned in API responses.

                  - `type: "s3_mount"`

                  - `mount_path: string`

                    Where the folder is mounted in the sandbox.

                  - `region: string`

                    AWS Region of the bucket.

                  - `s3_uri: string`

                    The S3 folder, with exactly one trailing `/`. `{session_id}` is returned as written.

              - `system: string or null`

                System prompt. Null if unset.

              - `tools: array of BetaManagedAgentsBedrockAgentTool`

                Tool configurations available to the agent.

                - `BetaManagedAgentsAgentToolset20260401 object`

                  - `type: "agent_toolset_20260401"`

                  - `configs: array of BetaManagedAgentsAgentToolConfig`

                    - `BetaManagedAgentsBashToolConfig object`

                      Configuration for the bash tool.

                      - `type: "bash"`

                      - `enabled: boolean`

                      - `name: "bash"`

                      - `permission_policy: BetaManagedAgentsAlwaysAllowPolicy or BetaManagedAgentsAlwaysAskPolicy or BetaManagedAgentsAutoPolicy`

                        Permission policy for tool execution.

                        - `BetaManagedAgentsAlwaysAllowPolicy object`

                          Tool calls are automatically approved without user confirmation.

                          - `type: "always_allow"`

                        - `BetaManagedAgentsAlwaysAskPolicy object`

                          Tool calls require user confirmation before execution.

                          - `type: "always_ask"`

                        - `BetaManagedAgentsAutoPolicy object`

                          The server decides each tool call individually: it judges, from the tool, its input, and the session content so far, whether the call is safe to execute or high-risk, and evaluates it to allow when judged safe and to deny when judged high-risk. A call the server cannot reach a judgement on evaluates to ask, or for some causes to deny, for example when the organization is out of credits or has reached a spend limit.

                          - `type: "auto"`

                    - `BetaManagedAgentsEditToolConfig object`

                      Configuration for the edit tool.

                      - `type: "edit"`

                      - `enabled: boolean`

                      - `name: "edit"`

                      - `permission_policy: BetaManagedAgentsAlwaysAllowPolicy or BetaManagedAgentsAlwaysAskPolicy or BetaManagedAgentsAutoPolicy`

                        Permission policy for tool execution.

                        - `BetaManagedAgentsAlwaysAllowPolicy object`

                          Tool calls are automatically approved without user confirmation.

                        - `BetaManagedAgentsAlwaysAskPolicy object`

                          Tool calls require user confirmation before execution.

                        - `BetaManagedAgentsAutoPolicy object`

                          The server decides each tool call individually: it judges, from the tool, its input, and the session content so far, whether the call is safe to execute or high-risk, and evaluates it to allow when judged safe and to deny when judged high-risk. A call the server cannot reach a judgement on evaluates to ask, or for some causes to deny, for example when the organization is out of credits or has reached a spend limit.

                    - `BetaManagedAgentsReadToolConfig object`

                      Configuration for the read tool.

                      - `type: "read"`

                      - `enabled: boolean`

                      - `name: "read"`

                      - `permission_policy: BetaManagedAgentsAlwaysAllowPolicy or BetaManagedAgentsAlwaysAskPolicy or BetaManagedAgentsAutoPolicy`

                        Permission policy for tool execution.

                        - `BetaManagedAgentsAlwaysAllowPolicy object`

                          Tool calls are automatically approved without user confirmation.

                        - `BetaManagedAgentsAlwaysAskPolicy object`

                          Tool calls require user confirmation before execution.

                        - `BetaManagedAgentsAutoPolicy object`

                          The server decides each tool call individually: it judges, from the tool, its input, and the session content so far, whether the call is safe to execute or high-risk, and evaluates it to allow when judged safe and to deny when judged high-risk. A call the server cannot reach a judgement on evaluates to ask, or for some causes to deny, for example when the organization is out of credits or has reached a spend limit.

                    - `BetaManagedAgentsWriteToolConfig object`

                      Configuration for the write tool.

                      - `type: "write"`

                      - `enabled: boolean`

                      - `name: "write"`

                      - `permission_policy: BetaManagedAgentsAlwaysAllowPolicy or BetaManagedAgentsAlwaysAskPolicy or BetaManagedAgentsAutoPolicy`

                        Permission policy for tool execution.

                        - `BetaManagedAgentsAlwaysAllowPolicy object`

                          Tool calls are automatically approved without user confirmation.

                        - `BetaManagedAgentsAlwaysAskPolicy object`

                          Tool calls require user confirmation before execution.

                        - `BetaManagedAgentsAutoPolicy object`

                          The server decides each tool call individually: it judges, from the tool, its input, and the session content so far, whether the call is safe to execute or high-risk, and evaluates it to allow when judged safe and to deny when judged high-risk. A call the server cannot reach a judgement on evaluates to ask, or for some causes to deny, for example when the organization is out of credits or has reached a spend limit.

                    - `BetaManagedAgentsGlobToolConfig object`

                      Configuration for the glob tool.

                      - `type: "glob"`

                      - `enabled: boolean`

                      - `name: "glob"`

                      - `permission_policy: BetaManagedAgentsAlwaysAllowPolicy or BetaManagedAgentsAlwaysAskPolicy or BetaManagedAgentsAutoPolicy`

                        Permission policy for tool execution.

                        - `BetaManagedAgentsAlwaysAllowPolicy object`

                          Tool calls are automatically approved without user confirmation.

                        - `BetaManagedAgentsAlwaysAskPolicy object`

                          Tool calls require user confirmation before execution.

                        - `BetaManagedAgentsAutoPolicy object`

                          The server decides each tool call individually: it judges, from the tool, its input, and the session content so far, whether the call is safe to execute or high-risk, and evaluates it to allow when judged safe and to deny when judged high-risk. A call the server cannot reach a judgement on evaluates to ask, or for some causes to deny, for example when the organization is out of credits or has reached a spend limit.

                    - `BetaManagedAgentsGrepToolConfig object`

                      Configuration for the grep tool.

                      - `type: "grep"`

                      - `enabled: boolean`

                      - `name: "grep"`

                      - `permission_policy: BetaManagedAgentsAlwaysAllowPolicy or BetaManagedAgentsAlwaysAskPolicy or BetaManagedAgentsAutoPolicy`

                        Permission policy for tool execution.

                        - `BetaManagedAgentsAlwaysAllowPolicy object`

                          Tool calls are automatically approved without user confirmation.

                        - `BetaManagedAgentsAlwaysAskPolicy object`

                          Tool calls require user confirmation before execution.

                        - `BetaManagedAgentsAutoPolicy object`

                          The server decides each tool call individually: it judges, from the tool, its input, and the session content so far, whether the call is safe to execute or high-risk, and evaluates it to allow when judged safe and to deny when judged high-risk. A call the server cannot reach a judgement on evaluates to ask, or for some causes to deny, for example when the organization is out of credits or has reached a spend limit.

                    - `BetaManagedAgentsWebFetchToolConfig object`

                      Configuration for the web_fetch tool.

                      - `type: "web_fetch"`

                      - `enabled: boolean`

                      - `name: "web_fetch"`

                      - `permission_policy: BetaManagedAgentsAlwaysAllowPolicy or BetaManagedAgentsAlwaysAskPolicy or BetaManagedAgentsAutoPolicy`

                        Permission policy for tool execution.

                        - `BetaManagedAgentsAlwaysAllowPolicy object`

                          Tool calls are automatically approved without user confirmation.

                        - `BetaManagedAgentsAlwaysAskPolicy object`

                          Tool calls require user confirmation before execution.

                        - `BetaManagedAgentsAutoPolicy object`

                          The server decides each tool call individually: it judges, from the tool, its input, and the session content so far, whether the call is safe to execute or high-risk, and evaluates it to allow when judged safe and to deny when judged high-risk. A call the server cannot reach a judgement on evaluates to ask, or for some causes to deny, for example when the organization is out of credits or has reached a spend limit.

                      - `url_sources: BetaManagedAgentsWebFetchURLSources or null`

                        Which sources contribute URLs the tool may fetch, always in the object form. Null when not set, which allows every source.

                        - `client_tool_results: BetaManagedAgentsWebFetchURLSourceToolFilter or null`

                          Which custom tools' results contribute URLs that may be fetched. Null when not set, which allows every custom tool's results.

                          - `BetaManagedAgentsWebFetchURLSourceAll object`

                            Every URL from this source may be fetched. This is the default.

                            - `type: "all"`

                          - `BetaManagedAgentsWebFetchURLSourceNone object`

                            This source contributes no URLs that may be fetched.

                            - `type: "none"`

                          - `BetaManagedAgentsWebFetchURLSourceOnly object`

                            Only the named tools' results contribute URLs that may be fetched.

                            - `type: "only"`

                            - `tools: array of BetaManagedAgentsWebFetchURLSourceToolReference`

                              The tools whose results contribute. Between 1 and 128 entries, each with a different name. An empty list is rejected; use "none" to allow no tool's results.

                              - `type: "tool_reference"`

                                Must be "tool_reference".

                              - `name: string`

                                Name of the tool. Compared exactly, so upper and lower case letters are different.

                                minLength: 1, maxLength: 128

                          - `BetaManagedAgentsWebFetchURLSourceExcept object`

                            Every tool's results contribute URLs that may be fetched, except the named tools' results.

                            - `type: "except"`

                            - `tools: array of BetaManagedAgentsWebFetchURLSourceToolReference`

                              The tools whose results do not contribute. Between 1 and 128 entries, each with a different name. An empty list is rejected; use "all" to leave out no tool's results.

                              - `type: "tool_reference"`

                                Must be "tool_reference".

                              - `name: string`

                                Name of the tool. Compared exactly, so upper and lower case letters are different.

                                minLength: 1, maxLength: 128

                        - `server_tool_results: BetaManagedAgentsWebFetchURLSourceToolFilter or null`

                          Which of the web_search and web_fetch tools' results contribute URLs that may be fetched. Null when not set, which allows both.

                        - `user_input: BetaManagedAgentsWebFetchURLSourceUserInput or null`

                          Whether URLs in the text of user messages may be fetched. Null when not set, which allows them.

                          - `BetaManagedAgentsWebFetchURLSourceAll object`

                            Every URL from this source may be fetched. This is the default.

                          - `BetaManagedAgentsWebFetchURLSourceNone object`

                            This source contributes no URLs that may be fetched.

                      - `allowed_domains: optional array of string`

                      - `blocked_domains: optional array of string`

                      - `max_content_tokens: optional number or null`

                        format: int32

                    - `BetaManagedAgentsWebSearchToolConfig object`

                      Configuration for the web_search tool.

                      - `type: "web_search"`

                      - `enabled: boolean`

                      - `name: "web_search"`

                      - `permission_policy: BetaManagedAgentsAlwaysAllowPolicy or BetaManagedAgentsAlwaysAskPolicy or BetaManagedAgentsAutoPolicy`

                        Permission policy for tool execution.

                        - `BetaManagedAgentsAlwaysAllowPolicy object`

                          Tool calls are automatically approved without user confirmation.

                        - `BetaManagedAgentsAlwaysAskPolicy object`

                          Tool calls require user confirmation before execution.

                        - `BetaManagedAgentsAutoPolicy object`

                          The server decides each tool call individually: it judges, from the tool, its input, and the session content so far, whether the call is safe to execute or high-risk, and evaluates it to allow when judged safe and to deny when judged high-risk. A call the server cannot reach a judgement on evaluates to ask, or for some causes to deny, for example when the organization is out of credits or has reached a spend limit.

                      - `allowed_domains: optional array of string`

                      - `blocked_domains: optional array of string`

                      - `user_location: optional BetaManagedAgentsUserLocation or null`

                        Approximate user location for search result localization.

                        - `type: "approximate"`

                          Location precision. Only "approximate" is supported.

                        - `city: optional string or null`

                          City name.

                          minLength: 1, maxLength: 255

                        - `country: optional string or null`

                          Two-letter ISO 3166-1 country code, uppercase.

                          pattern: ^[A-Z]{2}$

                        - `region: optional string or null`

                          Region or state name.

                          minLength: 1, maxLength: 255

                        - `timezone: optional string or null`

                          IANA timezone identifier, e.g. "America/Los_Angeles".

                          minLength: 1, maxLength: 255

                  - `default_config: BetaManagedAgentsAgentToolsetDefaultConfig`

                    Resolved default configuration for agent tools.

                    - `enabled: boolean`

                    - `permission_policy: BetaManagedAgentsAlwaysAllowPolicy or BetaManagedAgentsAlwaysAskPolicy or BetaManagedAgentsAutoPolicy`

                      Permission policy for tool execution.

                      - `BetaManagedAgentsAlwaysAllowPolicy object`

                        Tool calls are automatically approved without user confirmation.

                      - `BetaManagedAgentsAlwaysAskPolicy object`

                        Tool calls require user confirmation before execution.

                      - `BetaManagedAgentsAutoPolicy object`

                        The server decides each tool call individually: it judges, from the tool, its input, and the session content so far, whether the call is safe to execute or high-risk, and evaluates it to allow when judged safe and to deny when judged high-risk. A call the server cannot reach a judgement on evaluates to ask, or for some causes to deny, for example when the organization is out of credits or has reached a spend limit.

                - `BetaManagedAgentsMCPToolset object`

                  - `type: "mcp_toolset"`

                  - `configs: array of BetaManagedAgentsMCPToolConfig`

                    - `enabled: boolean`

                    - `name: string`

                    - `permission_policy: BetaManagedAgentsAlwaysAllowPolicy or BetaManagedAgentsAlwaysAskPolicy or BetaManagedAgentsAutoPolicy`

                      Permission policy for tool execution.

                      - `BetaManagedAgentsAlwaysAllowPolicy object`

                        Tool calls are automatically approved without user confirmation.

                      - `BetaManagedAgentsAlwaysAskPolicy object`

                        Tool calls require user confirmation before execution.

                      - `BetaManagedAgentsAutoPolicy object`

                        The server decides each tool call individually: it judges, from the tool, its input, and the session content so far, whether the call is safe to execute or high-risk, and evaluates it to allow when judged safe and to deny when judged high-risk. A call the server cannot reach a judgement on evaluates to ask, or for some causes to deny, for example when the organization is out of credits or has reached a spend limit.

                  - `default_config: BetaManagedAgentsMCPToolsetDefaultConfig`

                    Resolved default configuration for all tools from an MCP server.

                    - `enabled: boolean`

                    - `permission_policy: BetaManagedAgentsAlwaysAllowPolicy or BetaManagedAgentsAlwaysAskPolicy or BetaManagedAgentsAutoPolicy`

                      Permission policy for tool execution.

                      - `BetaManagedAgentsAlwaysAllowPolicy object`

                        Tool calls are automatically approved without user confirmation.

                      - `BetaManagedAgentsAlwaysAskPolicy object`

                        Tool calls require user confirmation before execution.

                      - `BetaManagedAgentsAutoPolicy object`

                        The server decides each tool call individually: it judges, from the tool, its input, and the session content so far, whether the call is safe to execute or high-risk, and evaluates it to allow when judged safe and to deny when judged high-risk. A call the server cannot reach a judgement on evaluates to ask, or for some causes to deny, for example when the organization is out of credits or has reached a spend limit.

                  - `mcp_server_name: string`

                - `BetaManagedAgentsCustomTool object`

                  A custom tool as returned in API responses.

                  - `type: "custom"`

                  - `description: string`

                  - `input_schema: BetaManagedAgentsCustomToolInputSchema`

                    JSON Schema for custom tool input parameters.

                    - `type: "object"`

                    - `properties: optional map[unknown] or null`

                    - `required: optional array of string or null`

                  - `name: string`

                  - `permission_policy: optional BetaManagedAgentsAlwaysAllowPolicy or BetaManagedAgentsAlwaysAskPolicy or BetaManagedAgentsAutoPolicy`

                    Permission policy for this tool. Can be absent when none was set, which means always_allow.

                    - `BetaManagedAgentsAlwaysAllowPolicy object`

                      Tool calls are automatically approved without user confirmation.

                    - `BetaManagedAgentsAlwaysAskPolicy object`

                      Tool calls require user confirmation before execution.

                    - `BetaManagedAgentsAutoPolicy object`

                      The server decides each tool call individually: it judges, from the tool, its input, and the session content so far, whether the call is safe to execute or high-risk, and evaluates it to allow when judged safe and to deny when judged high-risk. A call the server cannot reach a judgement on evaluates to ask, or for some causes to deny, for example when the organization is out of credits or has reached a spend limit.

                - `BetaManagedAgentsMemoryToolset20261030 object`

                  The memory toolset of an agent, with every default filled in.

                  - `type: "memory_toolset_20261030"`

                  - `configs: array of BetaManagedAgentsMemoryToolConfig`

                    The entries the request sent, in its order. Empty if it sent none.

                    - `type: BetaManagedAgentsMemoryToolName`

                      The same value as `name`.

                      - `"memory_list"`

                      - `"memory_read"`

                      - `"memory_search"`

                      - `"memory_write"`

                      - `"memory_str_replace"`

                      - `"memory_append"`

                      - `"memory_delete"`

                    - `enabled: boolean`

                    - `name: BetaManagedAgentsMemoryToolName`

                      Memory tool identifier. `memory_list`, `memory_read` and `memory_search` read. `memory_write`, `memory_str_replace`, `memory_append` and `memory_delete` write.

                    - `permission_policy: BetaManagedAgentsAlwaysAllowPolicy or BetaManagedAgentsAlwaysAskPolicy or BetaManagedAgentsAutoPolicy`

                      Permission policy for tool execution.

                      - `BetaManagedAgentsAlwaysAllowPolicy object`

                        Tool calls are automatically approved without user confirmation.

                      - `BetaManagedAgentsAlwaysAskPolicy object`

                        Tool calls require user confirmation before execution.

                      - `BetaManagedAgentsAutoPolicy object`

                        The server decides each tool call individually: it judges, from the tool, its input, and the session content so far, whether the call is safe to execute or high-risk, and evaluates it to allow when judged safe and to deny when judged high-risk. A call the server cannot reach a judgement on evaluates to ask, or for some causes to deny, for example when the organization is out of credits or has reached a spend limit.

                  - `default_config: BetaManagedAgentsAgentToolsetDefaultConfig`

                    Resolved default configuration for agent tools.

              - `version: number`

                Version of the agent the snapshot was taken from.

                format: int32

      - `name: string`

        Human-readable name of the agent.

      - `skills: array of BetaManagedAgentsSandboxSkill`

        Folders of skills available to the agent, with `{session_id}` filled in.

        - `BetaManagedAgentsSandboxPathSkill object`

          A folder in the session's sandbox that contains skills, as returned in API responses.

        - `BetaManagedAgentsS3MountSkill object`

          An S3 folder that contains skills, as returned in API responses.

      - `system: string or null`

        System prompt. Null if unset.

      - `tools: array of BetaManagedAgentsBedrockAgentTool`

        Tool configurations available to the agent.

        - `BetaManagedAgentsAgentToolset20260401 object`

        - `BetaManagedAgentsMCPToolset object`

        - `BetaManagedAgentsCustomTool object`

          A custom tool as returned in API responses.

        - `BetaManagedAgentsMemoryToolset20261030 object`

          The memory toolset of an agent, with every default filled in.

      - `version: number`

        Version of the agent the session was created from.

        format: int32

    - `budget: optional BetaManagedAgentsBudgetLimit or null`

      The session's budget after the update: the new budget when set or replaced, or null when the update removed it. Present only when the update changed the budget.

      - `type: "limit"`

      - `max_list_cost: BetaMonetaryAmount`

        Maximum list cost the session may accrue. List price is used regardless of any negotiated discount, so the cap fires at or before the actual charge.

        - `amount: string`

          Amount in minor units of the currency, as an integer decimal string with no leading zeros: "2500" is $25.00 and "50" is fifty cents. A string rather than a number so no float rounding is ever applied.

          maxLength: 19, pattern: ^(0|[1-9]\d*)$

        - `currency: BetaCurrency`

          Uppercase ISO-4217 currency code. `USD` is the only currency currently supported; the accepted set is closed and grows only when a new currency is priced.

    - `metadata: optional map[string]`

      The session's full metadata after the update, when this field has entries. If the field is absent or `{}`, the metadata did not change or was cleared. To get the metadata, read the session.

    - `title: optional string`

      The session's new title. Present only when the update changed it.

  - `BetaManagedAgentsSessionDeletedEvent object`

    Emitted when a session has been deleted. Terminates any active event stream — no further events will be emitted for this session.

    - `type: "session.deleted"`

    - `id: string`

      Unique identifier for this event.

    - `processed_at: string`

      Timestamp when the session was deleted.

      format: date-time

  - `BetaManagedAgentsSessionUsageEvent object`

    Periodic snapshot of the session's cumulative usage and tracked list cost.

    - `type: "session.usage"`

    - `id: string`

      Unique identifier for this event.

    - `processed_at: string`

      Timestamp when the snapshot was taken.

      format: date-time

    - `usage: BetaManagedAgentsSessionUsageSnapshot`

      The session's cumulative usage at the snapshot time.

      - `active_seconds: optional number`

        Cumulative time in seconds during which the session had at least one thread in running status. Overlapping activity from concurrent threads is counted once. This is the duration the session's runtime cost is priced on.

        format: double

      - `cache_creation: optional BetaManagedAgentsCacheCreationUsage`

        Tokens used to create prompt cache entries, broken down by cache TTL.

        - `ephemeral_1h_input_tokens: optional number`

          Tokens used to create 1-hour ephemeral cache entries.

          format: int64

        - `ephemeral_5m_input_tokens: optional number`

          Tokens used to create 5-minute ephemeral cache entries.

          format: int64

      - `cache_read_input_tokens: optional number`

        Total tokens read from prompt cache.

        format: int64

      - `input_tokens: optional number`

        Total input tokens consumed across all turns.

        format: int64

      - `list_cost: optional BetaMonetaryAmount`

        Cumulative list cost of the session across all turns, priced at public list rates.

      - `output_tokens: optional number`

        Total output tokens generated across all turns.

        format: int64

      - `server_tool_use: optional BetaManagedAgentsServerToolUsage`

        Cumulative server-executed tool usage across all turns.

        - `web_fetch_requests: optional number`

          Number of server-executed web fetch requests.

          format: int32

        - `web_search_requests: optional number`

          Number of server-executed web search requests.

          format: int32

    - `budget: optional BetaManagedAgentsBudgetLimit or null`

      The session's configured budget at the snapshot time, or null when the session has no budget.

  - `BetaManagedAgentsBedrockAgentMCPElicitationEvent object`

    An MCP server needs a person to act before it can finish a tool call, for example to sign in or give consent at a link. MCP calls this an elicitation. The person is the one who signed in through an identity provider and created the session: the `person_actor` in the session's `created_by`. The service sends this event only on a session that a person created and whose agent names a gateway that takes the person's token. On any other session, for example one whose `created_by` is a `role_actor`, a tool call whose MCP server asks ends with an error result.

    Show the request to the person, then send a `user.mcp_elicitation_response` event. Until then, or until a `user.interrupt` reaches the thread, the call waits. Such an interrupt ends the tool call with an error result, and the service applies no answer after it. The wait has no default answer and no time limit, but you can answer only while the session accepts events: a terminated or archived session accepts none. If the person needs a new link, send `accept`. A new link comes only if the MCP server asks again.

    Act on this event when it arrives. Do not wait for `session.status_idle`, which comes only when every thread is idle. The `session.thread_status_idle` event of the waiting thread has `stop_reason.type` `requires_action`, and its `stop_reason.event_ids` holds this event's id.

    - `type: "agent.mcp_elicitation"`

    - `id: string`

      Identifier for this event. A child thread's event has two copies, one in each stream, with the same id. A `user.mcp_elicitation_response` names it in `mcp_elicitation_id`.

      pattern: ^sevt_(local_)?01[1-9A-HJ-NP-Za-km-z]{22}$

    - `mcp_server_name: string`

      Name of the MCP server that asks. It is the same name as on the `agent.mcp_tool_use` event of the waiting call, and it names an entry of `mcp_servers` on the agent whose thread made the call.

    - `mcp_tool_use_id: string`

      The id of the `agent.mcp_tool_use` event of the waiting call. That event has the tool's name. If a child thread made the call, that event may be in the child thread's stream and not in the primary thread's stream. On the primary thread's copy of this event, `session_thread_id` names that thread.

      pattern: ^sevt_(local_)?01[1-9A-HJ-NP-Za-km-z]{22}$

    - `processed_at: string`

      Timestamp when this event was processed.

      format: date-time

    - `request: BetaManagedAgentsBedrockMCPElicitationRequest`

      What the MCP server asks the person to do.

      - `BetaManagedAgentsBedrockMCPElicitationURLRequest object`

        A link that the MCP server asks the person to open. The MCP server writes both the link and the message, and the service checks the form of the link and its host, not the page that it leads to. Every AWS account shares that host, so the host does not show who made the link or where it leads. Treat the link and the message as untrusted content from the MCP server. Show the person the whole link and which MCP server asks (`mcp_server_name` on the `agent.mcp_elicitation` event). Do not fetch or open the link until the person chooses to. Open it in a browser view that neither your application nor a model can read.

        - `type: "url"`

        - `message: string`

          Plain text from the MCP server, at most 10,000 characters. Empty when the MCP server gave none. The service takes the link out of this text: a word that holds the link's host reads `[link removed]`, and the whole text reads `[link removed]` when another word holds a part of the link that can be secret. Show it as plain text. Do not turn any address in it into a clickable link.

        - `url: string or null`

          The link, an `https` address of at most 8,192 bytes on the host `bedrock-agentcore.{region}.amazonaws.com`, where `{region}` is the AWS Region in the gateway's `gateway_arn`, with no port, user name or password. Only the person who created the session can read it. Every other caller gets null: to get the link, your application must read this event while signed in as that person.

    - `session_thread_id: string or null`

      The id of the child thread that made the call. It has a value only on the copy of this event in the primary thread's stream. Null on the child thread's own stream, and when the primary thread made the call. Both copies have the same `id`, so answer once.

      pattern: ^sthr_(local_)?01[1-9A-HJ-NP-Za-km-z]{22}$

  - `BetaManagedAgentsBedrockUserMCPElicitationResponseEvent object`

    An answer to an `agent.mcp_elicitation`, as the service returns it. The event list holds only the answer that the service applied. The response to your send-events request holds this event for every answer, even for an answer that the service did not apply.

    - `type: "user.mcp_elicitation_response"`

    - `id: string`

      Unique identifier for this event.

      pattern: ^sevt_(local_)?01[1-9A-HJ-NP-Za-km-z]{22}$

    - `mcp_elicitation_id: string`

      The id of the `agent.mcp_elicitation` event that this answers.

      pattern: ^sevt_(local_)?01[1-9A-HJ-NP-Za-km-z]{22}$

    - `processed_at: string or null`

      Timestamp when the service applied the answer. Null until then, so it is always null in the response to your send-events request.

      format: date-time

    - `response: BetaManagedAgentsBedrockMCPElicitationResponse`

      The answer. More types can be added: if you read a type that you do not recognize, treat the elicitation as answered.

      - `BetaManagedAgentsBedrockMCPElicitationAccept object`

        Send this in any of three cases: your application has completed the consent (see the parameters of `user.mcp_elicitation_response`), the person has already given the same consent at a different link, or the person needs a new link. The service then makes the tool call again with the same input, and writes no second `agent.mcp_tool_use` event. If the tool is by then removed or disabled, or the `mcp_servers` entry of that name has changed, the service does not make the call, and the tool call ends with an error result. If the first call already changed something, that change can happen twice. `accept` does not show that the consent succeeded: only the MCP server knows that, and it can ask again with a new `agent.mcp_elicitation`.

        - `type: "accept"`

      - `BetaManagedAgentsBedrockMCPElicitationDecline object`

        The person said no. The tool call ends with an error result.

        - `type: "decline"`

      - `BetaManagedAgentsBedrockMCPElicitationCancel object`

        The person left without choosing. The tool call ends with an error result.

        - `type: "cancel"`

    - `sent_by: BetaManagedAgentsCallerIdentity or null`

      The caller that sent this event. Null when no sender was recorded.

    - `session_thread_id: string or null`

      The id of the child thread that waited. Null if the primary thread made the call. It can also be null in the response to your send-events request, for an answer that the service did not apply. This event is in the primary thread's stream.

      pattern: ^sthr_(local_)?01[1-9A-HJ-NP-Za-km-z]{22}$

  - `BetaManagedAgentsSpanModelRequestStartEvent object`

    Emitted when a model request is initiated by the agent.

    - `type: "span.model_request_start"`

    - `id: string`

      Unique identifier for this event.

    - `processed_at: string`

      Timestamp when the model request started.

      format: date-time

  - `BetaManagedAgentsSpanModelRequestEndEvent object`

    Emitted when a model request completes.

    - `type: "span.model_request_end"`

    - `id: string`

      Unique identifier for this event.

    - `is_error: boolean or null`

      Whether the model request resulted in an error.

    - `model_request_start_id: string`

      The id of the corresponding `span.model_request_start` event.

    - `model_usage: BetaManagedAgentsSpanModelUsage`

      Token usage for this model request.

      - `cache_creation_input_tokens: number`

        Tokens used to create prompt cache in this request.

        format: int32

      - `cache_read_input_tokens: number`

        Tokens read from prompt cache in this request.

        format: int32

      - `input_tokens: number`

        Input tokens consumed by this request.

        format: int32

      - `output_tokens: number`

        Output tokens generated by this request.

        format: int32

      - `speed: optional "standard" or "fast" or null`

        Inference speed tier this request actually ran at. Mirrors `usage.speed` on /v1/messages. Only present when the fast-mode beta is active.

        - `"standard"`

        - `"fast"`

    - `processed_at: string`

      Timestamp when the model request completed.

      format: date-time

  - `BetaManagedAgentsSpanOutcomeEvaluationStartEvent object`

    Emitted when an outcome evaluation cycle begins.

    - `type: "span.outcome_evaluation_start"`

    - `id: string`

      Unique identifier for this event.

    - `iteration: number`

      0-indexed revision cycle. 0 is the first evaluation; 1 is the re-evaluation after the first revision; etc.

      format: int32

    - `outcome_id: string`

      The `outc_` ID of the outcome being evaluated.

    - `processed_at: string`

      Timestamp when outcome evaluation started.

      format: date-time

  - `BetaManagedAgentsSpanOutcomeEvaluationOngoingEvent object`

    Periodic heartbeat emitted while an outcome evaluation cycle is in progress. Distinguishes 'evaluation is actively running' from 'evaluation is stuck' between the corresponding `span.outcome_evaluation_start` and `span.outcome_evaluation_end` events.

    - `type: "span.outcome_evaluation_ongoing"`

    - `id: string`

      Unique identifier for this event.

    - `iteration: number`

      0-indexed revision cycle, matching the corresponding `span.outcome_evaluation_start`.

      format: int32

    - `outcome_id: string`

      The `outc_` ID of the outcome being evaluated.

    - `processed_at: string`

      Timestamp when this heartbeat was emitted.

      format: date-time

  - `BetaManagedAgentsSpanOutcomeEvaluationEndEvent object`

    Emitted when an outcome evaluation cycle completes. Carries the verdict and aggregate token usage. A verdict of `needs_revision` means another evaluation cycle follows; `satisfied`, `max_iterations_reached`, `failed`, or `interrupted` are terminal — no further evaluation cycles follow.

    - `type: "span.outcome_evaluation_end"`

    - `id: string`

      Unique identifier for this event.

    - `explanation: string`

      Human-readable explanation of the verdict. For `needs_revision`, describes which criteria failed and why.

    - `iteration: number`

      0-indexed revision cycle, matching the corresponding `span.outcome_evaluation_start`.

      format: int32

    - `outcome_evaluation_start_id: string`

      The id of the corresponding `span.outcome_evaluation_start` event.

    - `outcome_id: string`

      The `outc_` ID of the outcome being evaluated.

    - `processed_at: string`

      Timestamp when outcome evaluation ended.

      format: date-time

    - `result: string`

      Evaluation verdict. 'satisfied': criteria met, session goes idle. 'needs_revision': criteria not met, another revision cycle follows. 'max_iterations_reached': evaluation budget exhausted with criteria still unmet — one final acknowledgment turn follows before the session goes idle, but no further evaluation runs. 'failed': grader determined the rubric does not apply to the deliverables. 'interrupted': user sent an interrupt while evaluation was in progress.

    - `usage: BetaManagedAgentsSpanModelUsage`

      Aggregate token usage for this evaluation cycle. Sums across all grader model requests within the cycle.

- `next_page: optional string`

  Opaque cursor for the next page. Omitted when there are no more results.

  pattern: ^page_[A-Za-z0-9_-]+$

### Example

```bash
curl https://bedrock.$AWS_REGION.amazonaws.com/anthropic/v1/sessions/$SESSION_ID/threads/$THREAD_ID/events \
    -H 'anthropic-version: 2026-10-21' \
    -H 'anthropic-beta: managed-agents-2026-04-01' \
    --aws-sigv4 "aws:amz:$AWS_REGION:bedrock" \
    --user "$AWS_ACCESS_KEY_ID:$AWS_SECRET_ACCESS_KEY" \
    -H "x-amz-security-token: $AWS_SESSION_TOKEN"
```

#### Response (200)

```json
{
  "data": [
    {
      "id": "sevt_011CZkZGPp1iBcp4kaQSihUm",
      "content": [
        {
          "text": "Summarize claim 2291.",
          "type": "text"
        }
      ],
      "sent_by": {
        "arn": "arn:aws:iam::111122223333:role/ExampleRole",
        "role_id": "AROAEXAMPLEID",
        "type": "role_actor"
      },
      "type": "user.message",
      "processed_at": "2026-03-15T10:00:00Z"
    }
  ],
  "next_page": "page_N"
}
```

## Stream Session Thread Events

**GET** `/anthropic/v1/sessions/{session_id}/threads/{thread_id}/stream`

Streams the thread's events. The result of a built-in tool call can be a `user.tool_result` event or an `agent.tool_result` event, so handle both.

### Path parameters

- `session_id: string`

  Unique identifier of the session the thread belongs to.

- `thread_id: string`

  Thread ID to stream events from.

### Query parameters

- `"event_deltas[]": optional array of BetaManagedAgentsBedrockDeltaType`

  When set, this connection also receives streaming deltas (`event_start`, `event_delta`) while an event is being produced, before the event itself arrives. Deltas are best-effort; when the final event is produced it carries the complete content. A model request that ends early (an error or interrupt) produces no final event — its terminal `span.model_request_end` closes the preview. Accepts one or more event types to preview and may be repeated: `agent.message` streams `content_delta` fragments; `agent.thinking` is start-only — a signal that the agent has begun extended thinking, concluded by the `agent.thinking` event itself. Only previews of the requested event types are sent.

  - `"agent.message"`

  - `"agent.thinking"`

### Headers

- `"anthropic-version": optional string`

  The version of the Claude API you want to use.

  Read more about versioning and our version history [here](https://platform.claude.com/docs/en/api/versioning?sdk=http).

- `"anthropic-beta": optional array of AnthropicBeta`

  This endpoint is in beta: requests must send `managed-agents-2026-04-01` in this header.

  - `string`

  - `"computer-use-2024-10-22"`

  - `"computer-use-2025-01-24"`

  - `"output-128k-2025-02-19"`

  - `"mcp-client-2025-04-04"`

  - `"mcp-client-2025-11-20"`

  - `"dev-full-thinking-2025-05-14"`

  - `"interleaved-thinking-2025-05-14"`

  - `"code-execution-2025-05-22"`

  - `"context-1m-2025-08-07"`

  - `"context-management-2025-06-27"`

  - `"model-context-window-exceeded-2025-08-26"`

  - `"fast-mode-2026-02-01"`

  - `"output-300k-2026-03-24"`

  - `"user-profiles-2026-03-24"`

  - `"user-profiles-2026-08-18"`

  - `"user-profiles-2026-09-04"`

  - `"advisor-tool-2026-03-01"`

  - `"managed-agents-2026-04-01"`

  - `"dreaming-2026-04-21"`

  - `"thinking-token-count-2026-05-13"`

  - `"server-side-fallback-2026-06-01"`

  - `"server-side-fallback-2026-07-01"`

  - `"fallback-credit-2026-06-01"`

  - `"fallback-credit-2026-07-01"`

  - `"agent-memory-2026-07-22"`

  - `"mid-conversation-tool-changes-2026-07-01"`

  - `"compact-2026-01-12"`

  - `"computer-use-2025-11-24"`

  - `"mcp-tunnels-2026-06-22"`

  - `"structured-outputs-2025-11-13"`

  - `"task-budgets-2026-03-13"`

  - `"thinking-display-updates-2026-08-18"`

  - `"mid-conversation-output-config-2026-07-01"`

  - `"thinking-binding-controls-2026-08-01"`

  - `"mid-conversation-system-clear-at-2026-08-21"`

  - `"compact-2026-09-04"`

  - `"inline-tools-2026-09-15"`

  - `"mcp-client-2026-09-15"`

  - `"ce-plugins-2026-09-01"`

  - `"spend-limit-reads-2026-09-26"`

  - `"telemetry-destinations-2026-08-11"`

  - `"webhooks-2026-10-07"`

  - `"admin-user-sign-out-2026-10-08"`

  - `"message-threads-2026-08-12"`

  - `"analytics-usage-cost-2026-08-24"`

  - `"experimental-claude-tag-2026-10-21"`

  - `"admin-ip-allowlist-2026-10-22"`

  - `"ce-claude-code-managed-settings-2026-10-06"`

  - `"ce-connectors-2026-09-16"`

  - `"ce-project-tags-2026-10-09"`

  - `"efs-2026-10-01"`

  - `"google-managed-data-controls-2026-09-01"`

  - `"mcp-client-2026-11-21"`

  - `"platform-efs-attestation-2026-11-05"`

  - `"resumption-2026-10-08"`

  - `"thinking-display-titles-2026-12-01"`

  - `"user-profiles-billing-2026-10-01"`

### Returns

- `BetaManagedAgentsStreamBedrockSessionThreadEvents = BetaManagedAgentsBedrockUserMessageEvent or BetaManagedAgentsBedrockUserInterruptEvent or BetaManagedAgentsBedrockUserToolConfirmationEvent or 36 more`

  Server-sent event in a single thread's stream.

  - `BetaManagedAgentsBedrockUserMessageEvent object`

    A user message event in the session conversation.

    - `type: "user.message"`

    - `id: string`

      Unique identifier for this event.

      pattern: ^sevt_(local_)?01[1-9A-HJ-NP-Za-km-z]{22}$

    - `content: array of BetaManagedAgentsTextBlock or BetaManagedAgentsImageBlock or BetaManagedAgentsDocumentBlock or BetaManagedAgentsRedactedBlock`

      Array of content blocks comprising the user message.

      - `BetaManagedAgentsTextBlock object`

        Regular text content.

        - `type: "text"`

        - `text: string`

          The text content.

          minLength: 1

      - `BetaManagedAgentsImageBlock object`

        Image content specified directly as base64 data or as a reference via a URL.

        - `type: "image"`

        - `source: BetaManagedAgentsBase64ImageSource or BetaManagedAgentsURLImageSource or BetaManagedAgentsFileImageSource`

          The source of the image data.

          - `BetaManagedAgentsBase64ImageSource object`

            Base64-encoded image data.

            - `type: "base64"`

            - `data: string`

              Base64-encoded image data.

              minLength: 1

            - `media_type: string`

              MIME type of the image (e.g., "image/png", "image/jpeg", "image/gif", "image/webp").

              minLength: 1

          - `BetaManagedAgentsURLImageSource object`

            Image referenced by URL.

            - `type: "url"`

            - `url: string`

              URL of the image to fetch.

              minLength: 1

          - `BetaManagedAgentsFileImageSource object`

            Image referenced by file ID.

            - `type: "file"`

            - `file_id: string`

              ID of a previously uploaded file.

              minLength: 1

      - `BetaManagedAgentsDocumentBlock object`

        Document content, either specified directly as base64 data, as text, or as a reference via a URL.

        - `type: "document"`

        - `source: BetaManagedAgentsBase64DocumentSource or BetaManagedAgentsPlainTextDocumentSource or BetaManagedAgentsURLDocumentSource or BetaManagedAgentsFileDocumentSource`

          The source of the document data.

          - `BetaManagedAgentsBase64DocumentSource object`

            Base64-encoded document data.

            - `type: "base64"`

            - `data: string`

              Base64-encoded document data.

              minLength: 1

            - `media_type: string`

              MIME type of the document (e.g., "application/pdf").

              minLength: 1

          - `BetaManagedAgentsPlainTextDocumentSource object`

            Plain text document content.

            - `type: "text"`

            - `data: string`

              The plain text content.

              minLength: 1

            - `media_type: "text/plain"`

              MIME type of the text content. Must be "text/plain".

          - `BetaManagedAgentsURLDocumentSource object`

            Document referenced by URL.

            - `type: "url"`

            - `url: string`

              URL of the document to fetch.

              minLength: 1

          - `BetaManagedAgentsFileDocumentSource object`

            Document referenced by file ID.

            - `type: "file"`

            - `file_id: string`

              ID of a previously uploaded file.

              minLength: 1

        - `context: optional string or null`

          Additional context about the document for the model.

        - `title: optional string or null`

          The title of the document.

      - `BetaManagedAgentsRedactedBlock object`

        Placeholder for content withheld by Anthropic model policy.

        - `type: "redacted"`

    - `sent_by: BetaManagedAgentsCallerIdentity or null`

      The caller that sent this event. Null when no sender was recorded.

      - `BetaManagedAgentsPersonActor object`

        A person who signed in through an identity provider.

        - `type: "person_actor"`

        - `issuer: string`

          The person's identity provider.

          maxLength: 512

        - `subject: string`

          The person's subject at that identity provider.

          maxLength: 1024

      - `BetaManagedAgentsRoleActor object`

        An IAM role.

        - `type: "role_actor"`

        - `arn: string`

          The IAM role's ARN.

          maxLength: 768

        - `role_id: string`

          The IAM role's unique ID.

          maxLength: 128

      - `BetaManagedAgentsIAMUserActor object`

        An IAM user.

        - `type: "iam_user_actor"`

        - `arn: string`

          The IAM user's ARN at the time of the request. Renaming the user changes its ARN and not its ID.

          maxLength: 768

        - `iam_user_id: string`

          The IAM user's unique ID.

          maxLength: 128

      - `BetaManagedAgentsRootUserActor object`

        The root user of an AWS account.

        - `type: "root_user_actor"`

        - `arn: string`

          The root user's ARN.

          maxLength: 768

    - `processed_at: optional string`

      Timestamp when the agent finished processing this message. Omitted while the event is queued.

      format: date-time

  - `BetaManagedAgentsBedrockUserInterruptEvent object`

    An interrupt event that pauses agent execution and returns control to the user.

    - `type: "user.interrupt"`

    - `id: string`

      Unique identifier for this event.

      pattern: ^sevt_(local_)?01[1-9A-HJ-NP-Za-km-z]{22}$

    - `sent_by: BetaManagedAgentsCallerIdentity or null`

      The caller that sent this event. Null when no sender was recorded.

    - `processed_at: optional string`

      Timestamp when the interrupt was processed. Omitted while the event is queued.

      format: date-time

    - `session_thread_id: optional string`

      If absent, interrupts every non-archived thread in a multiagent session (or the primary alone in a single-agent session). If present, interrupts only the named thread.

      pattern: ^sthr_(local_)?01[1-9A-HJ-NP-Za-km-z]{22}$

  - `BetaManagedAgentsBedrockUserToolConfirmationEvent object`

    A tool confirmation event that approves or denies a pending tool execution.

    - `type: "user.tool_confirmation"`

    - `id: string`

      Unique identifier for this event.

      pattern: ^sevt_(local_)?01[1-9A-HJ-NP-Za-km-z]{22}$

    - `result: "allow" or "deny"`

      The confirmation result: 'allow' or 'deny'.

      - `"allow"`

      - `"deny"`

    - `sent_by: BetaManagedAgentsCallerIdentity or null`

      The caller that sent this event. Null when no sender was recorded.

    - `tool_use_id: string`

      The id of the `agent.tool_use`, `agent.mcp_tool_use` or `agent.custom_tool_use` event this confirmation answers. That event has `evaluated_permission` `ask`. A `session.status_idle` event's `stop_reason.event_ids` field can also list the id, but that event can come much later, or never.

      pattern: ^(sevt_|toolu_)[A-Za-z0-9_-]+$

    - `deny_message: optional string`

      Message providing context for a 'deny' decision.

    - `processed_at: optional string`

      Timestamp when the confirmation was processed. Omitted while the event is queued.

      format: date-time

    - `session_thread_id: optional string`

      Set by the server to the subagent thread this confirmation was routed to. Omitted when it was routed to the primary thread.

      pattern: ^sthr_(local_)?01[1-9A-HJ-NP-Za-km-z]{22}$

  - `BetaManagedAgentsBedrockUserCustomToolResultEvent object`

    Event sent by the client providing the result of a custom tool execution.

    - `type: "user.custom_tool_result"`

    - `id: string`

      Unique identifier for this event.

      pattern: ^sevt_(local_)?01[1-9A-HJ-NP-Za-km-z]{22}$

    - `custom_tool_use_id: string`

      The id of the `agent.custom_tool_use` event this result corresponds to. A `session.status_idle` event's `stop_reason.event_ids` field can also list the id, but that event can come much later, or never.

    - `sent_by: BetaManagedAgentsCallerIdentity or null`

      The caller that sent this event. Null when no sender was recorded.

    - `content: optional array of BetaManagedAgentsTextBlock or BetaManagedAgentsImageBlock or BetaManagedAgentsDocumentBlock or BetaManagedAgentsSearchResultBlock`

      The result content returned by the tool.

      - `BetaManagedAgentsTextBlock object`

        Regular text content.

      - `BetaManagedAgentsImageBlock object`

        Image content specified directly as base64 data or as a reference via a URL.

      - `BetaManagedAgentsDocumentBlock object`

        Document content, either specified directly as base64 data, as text, or as a reference via a URL.

      - `BetaManagedAgentsSearchResultBlock object`

        A block containing a web search result.

        - `type: "search_result"`

        - `citations: BetaManagedAgentsSearchResultCitations`

          Citation settings for this search result.

          - `enabled: boolean`

            Whether citations are enabled for this search result.

        - `content: array of BetaManagedAgentsSearchResultContent`

          Array of text content blocks from the search result.

          - `type: "text"`

          - `text: string`

            The text content.

            minLength: 1

        - `source: string`

          The URL source of the search result.

          minLength: 1

        - `title: string`

          The title of the search result.

          minLength: 1

    - `is_error: optional boolean`

      Whether the tool execution resulted in an error.

    - `processed_at: optional string`

      Timestamp when this result was processed. Omitted while the event is queued.

      format: date-time

    - `session_thread_id: optional string`

      Set by the server to the subagent thread this result was routed to. Omitted when it was routed to the primary thread.

      pattern: ^sthr_(local_)?01[1-9A-HJ-NP-Za-km-z]{22}$

  - `BetaManagedAgentsBedrockUserDefineOutcomeEvent object`

    A stored `user.define_outcome` event. It holds the server-generated `outcome_id` that the `span.outcome_evaluation_*` events reference. Amazon Bedrock does not support outcomes: a request that sends this event fails with a 400 error. When the error has details, `error.details.error_code` is `feature_unsupported_on_platform`.

    - `type: "user.define_outcome"`

    - `id: string`

      Unique identifier for this event.

      pattern: ^sevt_(local_)?01[1-9A-HJ-NP-Za-km-z]{22}$

    - `description: string`

      What the agent should produce. Copied from the input event.

    - `max_iterations: number or null`

      Evaluate-then-revise cycles before giving up. Null when the input event set none.

      format: int32

    - `outcome_id: string`

      Server-generated `outc_` ID for this outcome. Referenced by `span.outcome_evaluation_*` events and the session's `outcome_evaluations` list.

      pattern: ^outc_(local_)?01[1-9A-HJ-NP-Za-km-z]{22}$

    - `processed_at: string`

      The arrival time while the outcome waits, then the time the server processed the event.

      format: date-time

    - `rubric: BetaManagedAgentsFileRubric or BetaManagedAgentsTextRubric`

      How to grade the outcome.

      - `BetaManagedAgentsFileRubric object`

        Rubric referenced by a file uploaded via the Files API.

        - `type: "file"`

        - `file_id: string`

          ID of the rubric file.

      - `BetaManagedAgentsTextRubric object`

        Rubric content provided inline as text.

        - `type: "text"`

        - `content: string`

          Rubric content. Plain text or markdown — the grader treats it as freeform text.

    - `sent_by: BetaManagedAgentsCallerIdentity or null`

      The caller that sent this event. Null when no sender was recorded.

  - `BetaManagedAgentsUserToolResultEvent object`

    Event sent by the client providing the result of an agent-toolset tool execution. Only valid on `self_hosted` environments, where sandbox-routed tools are executed by the client rather than the server.

    - `type: "user.tool_result"`

    - `id: string`

      Unique identifier for this event.

    - `tool_use_id: string`

      The id of the `agent.tool_use` event this result corresponds to, which can be found in the last `session.status_idle` [event's](https://platform.claude.com/docs/en/api/beta/sessions/events/list?sdk=http#beta_managed_agents_session_requires_action.event_ids) `stop_reason.event_ids` field. If the session has `async_tools` enabled, the session may never enter the idle state, so watch for `agent.tool_use` events and not session status. Run a call only if its `evaluated_permission` is `allow`, or after a `user.tool_confirmation` allows it.

    - `content: optional array of BetaManagedAgentsTextBlock or BetaManagedAgentsImageBlock or BetaManagedAgentsDocumentBlock or BetaManagedAgentsSearchResultBlock`

      The result content returned by the tool.

      - `BetaManagedAgentsTextBlock object`

        Regular text content.

      - `BetaManagedAgentsImageBlock object`

        Image content specified directly as base64 data or as a reference via a URL.

      - `BetaManagedAgentsDocumentBlock object`

        Document content, either specified directly as base64 data, as text, or as a reference via a URL.

      - `BetaManagedAgentsSearchResultBlock object`

        A block containing a web search result.

    - `is_error: optional boolean or null`

      Whether the tool execution resulted in an error.

    - `processed_at: optional string or null`

      Timestamp when this result was processed.

      format: date-time

    - `session_thread_id: optional string or null`

      Set by the server to the subagent thread this result was routed to. Omitted when it was routed to the primary thread.

  - `BetaManagedAgentsBedrockSystemMessageEvent object`

    A mid-conversation system message event. Carries system-role content that is appended to the session as a `role: "system"` turn.

    - `type: "system.message"`

    - `id: string`

      Unique identifier for this event.

      pattern: ^sevt_(local_)?01[1-9A-HJ-NP-Za-km-z]{22}$

    - `content: array of BetaManagedAgentsSystemContentBlock`

      System content blocks. Text-only.

      - `type: "text"`

      - `text: string`

        The text content.

        minLength: 1

    - `sent_by: BetaManagedAgentsCallerIdentity or null`

      The caller that sent this event. Null when no sender was recorded.

    - `processed_at: optional string`

      Timestamp when this system message was processed. Omitted while the event is queued.

      format: date-time

  - `BetaManagedAgentsAgentCustomToolUseEvent object`

    Event emitted when the agent calls a custom tool. When `evaluated_permission` is present, act on it as soon as this event arrives, without waiting for `session.status_idle`: on `allow`, run the tool and send `user.custom_tool_result`; on `ask`, send `user.tool_confirmation`; on `deny`, do not run the tool. The session stays `running` while it has other work to do, so an idle event for this call can come much later, or never. When `evaluated_permission` is absent, no decision is shown and the server may have refused the call: run it only once a `session.status_idle` lists its id in `stop_reason.event_ids`, even if that takes a long time or never happens. In either case, the server can close a call before the client answers it, for example at an interrupt: a result for this event's id that the client did not send then appears on the thread that made the call. The call is then over: do not start the tool, stop it if it is running, and send nothing more for this id.

    - `type: "agent.custom_tool_use"`

    - `id: string`

      Unique identifier for this event.

    - `input: map[unknown]`

      Input parameters for the tool call.

    - `name: string`

      Name of the custom tool being called.

    - `processed_at: string`

      Timestamp when this tool use was processed.

      format: date-time

    - `evaluated_permission: optional BetaManagedAgentsAgentEvaluatedPermission`

      The server's permission decision for this call. allow: the call waits for the client to run the tool and send `user.custom_tool_result`. ask: the call waits for a `user.tool_confirmation` naming this event's id; if the client allows the call, it then runs the tool and sends `user.custom_tool_result` for the same id, and no new `agent.custom_tool_use` event comes for it. deny: the call is not for the client to run; the server closes it with an error result itself, and any result the client sends for this id has no effect. Can be absent, for example on events recorded before custom tools carried a permission policy. An absent value is not a decision, and the server may have refused the call: run such a call only once a `session.status_idle` lists its id in `stop_reason.event_ids`. If `evaluated_permission` is present, do not wait for an idle event.

      - `"allow"`

      - `"ask"`

      - `"deny"`

    - `evaluation: optional BetaManagedAgentsAgentToolEvaluation`

      Which resolved permission_policy produced evaluated_permission: always_allow, always_ask, or auto (with the server's per-invocation judgement). Absent when evaluated_permission is absent, and when the server refused the call before any policy applied (for example, the tool was removed from the session); such a refusal has evaluated_permission deny.

      - `BetaManagedAgentsAgentToolEvaluationAlwaysAllow object`

        The resolved permission_policy was always_allow; accompanies evaluated_permission "allow".

        - `type: "always_allow"`

      - `BetaManagedAgentsAgentToolEvaluationAlwaysAsk object`

        The resolved permission_policy was always_ask; accompanies evaluated_permission "ask".

        - `type: "always_ask"`

      - `BetaManagedAgentsAgentToolEvaluationAuto object`

        The resolved permission_policy was auto: the server judged this invocation individually.

        - `type: "auto"`

        - `evaluated_permission: BetaManagedAgentsAgentAutoEvaluatedPermission`

          The server's judgement for this invocation.

          - `BetaManagedAgentsAgentAutoEvaluatedPermissionAllow object`

            The server judged the invocation safe to execute without client approval.

            - `type: "allow"`

          - `BetaManagedAgentsAgentAutoEvaluatedPermissionAsk object`

            The server reached no judgement; the invocation is held for client approval.

            - `type: "ask"`

            - `reason_code: string`

              The judgement's grounds in registry-bound terms, for client branching and audit rather than end-user display. Open registry; currently "indeterminate" (no judgement was reached). Clients must tolerate values outside this set.

              maxLength: 64

          - `BetaManagedAgentsAgentAutoEvaluatedPermissionDeny object`

            The server judged the invocation high-risk, or reached no judgement and did not hold it for client approval (for example, because the organization is out of credits or has reached a spend limit): it is not executed, and an error tool result is appended in its place.

            - `type: "deny"`

            - `reason_code: string`

              The judgement's grounds in registry-bound terms. Open registry; currently "high_risk" (judged high-risk; the call does not run) and "indeterminate" (no judgement was reached; the call does not run). Clients must tolerate values outside this set.

              maxLength: 64

    - `session_thread_id: optional string or null`

      When set, this event was cross-posted from a subagent's thread to surface its custom tool use on the primary thread's stream. Empty on the thread's own events. Informational only: the server routes the matching `user.custom_tool_result` by `custom_tool_use_id`, so clients do not send it back.

  - `BetaManagedAgentsAgentMessageEvent object`

    An agent response event in the session conversation.

    - `type: "agent.message"`

    - `id: string`

      Unique identifier for this event.

    - `content: array of BetaManagedAgentsTextBlock or BetaManagedAgentsRedactedBlock`

      Array of text blocks comprising the agent response.

      - `BetaManagedAgentsTextBlock object`

        Regular text content.

      - `BetaManagedAgentsRedactedBlock object`

        Placeholder for content withheld by Anthropic model policy.

    - `processed_at: string`

      Timestamp when this response was generated.

      format: date-time

  - `BetaManagedAgentsAgentThinkingEvent object`

    Indicates the agent is making forward progress via extended thinking. A progress signal, not a content carrier.

    - `type: "agent.thinking"`

    - `id: string`

      Unique identifier for this event.

    - `processed_at: string`

      Timestamp when this thinking was produced.

      format: date-time

  - `BetaManagedAgentsAgentMCPToolUseEvent object`

    Event emitted when the agent invokes a tool provided by an MCP server.

    - `type: "agent.mcp_tool_use"`

    - `id: string`

      Unique identifier for this event.

    - `input: map[unknown]`

      Input parameters for the tool call.

    - `mcp_server_name: string`

      Name of the MCP server providing the tool.

    - `name: string`

      Name of the MCP tool being used.

    - `processed_at: string`

      Timestamp when this event was processed.

      format: date-time

    - `evaluated_permission: optional BetaManagedAgentsAgentEvaluatedPermission`

      The evaluated permission policy for this tool invocation.

    - `evaluation: optional BetaManagedAgentsAgentToolEvaluation`

      Which resolved permission_policy produced evaluated_permission: always_allow, always_ask, or auto (with the server's per-invocation judgement). Absent only when the server refused the call before any policy applied (for example, the named tool is not enabled in the session); such a refusal has evaluated_permission deny. An event recorded before this field existed reads as the arm its evaluated_permission implies (always_allow for allow, always_ask for ask).

    - `session_thread_id: optional string or null`

      When set, this event was cross-posted from a subagent's thread to surface its permission request on the primary thread's stream. Empty on the thread's own events. Informational only: the server routes the matching `user.tool_confirmation` by `tool_use_id`, so clients do not send it back.

  - `BetaManagedAgentsBedrockAgentMCPToolResultEvent object`

    Event representing the result of an MCP tool execution.

    - `type: "agent.mcp_tool_result"`

    - `id: string`

      Unique identifier for this event.

      pattern: ^sevt_(local_)?01[1-9A-HJ-NP-Za-km-z]{22}$

    - `content: array of BetaManagedAgentsTextBlock or BetaManagedAgentsImageBlock or BetaManagedAgentsDocumentBlock or BetaManagedAgentsSearchResultBlock`

      The result content returned by the tool.

      - `BetaManagedAgentsTextBlock object`

        Regular text content.

      - `BetaManagedAgentsImageBlock object`

        Image content specified directly as base64 data or as a reference via a URL.

      - `BetaManagedAgentsDocumentBlock object`

        Document content, either specified directly as base64 data, as text, or as a reference via a URL.

      - `BetaManagedAgentsSearchResultBlock object`

        A block containing a web search result.

    - `is_error: boolean`

      Whether the tool execution resulted in an error.

    - `mcp_tool_use_id: string`

      The id of the `agent.mcp_tool_use` event this result corresponds to.

      pattern: ^sevt_(local_)?01[1-9A-HJ-NP-Za-km-z]{22}$

    - `processed_at: string or null`

      Timestamp when this event was processed. Null while the result is queued.

      format: date-time

  - `BetaManagedAgentsAgentToolUseEvent object`

    Event emitted when the agent invokes a built-in agent tool.

    - `type: "agent.tool_use"`

    - `id: string`

      Unique identifier for this event.

    - `input: map[unknown]`

      Input parameters for the tool call.

    - `name: string`

      Name of the agent tool being used.

    - `processed_at: string`

      Timestamp when this event was processed.

      format: date-time

    - `evaluated_permission: optional BetaManagedAgentsAgentEvaluatedPermission`

      The evaluated permission policy for this tool invocation.

    - `evaluation: optional BetaManagedAgentsAgentToolEvaluation`

      Which resolved permission_policy produced evaluated_permission: always_allow, always_ask, or auto (with the server's per-invocation judgement). Absent only when the server refused the call before any policy applied (for example, the named tool is not enabled in the session); such a refusal has evaluated_permission deny. An event recorded before this field existed reads as the arm its evaluated_permission implies (always_allow for allow, always_ask for ask).

    - `session_thread_id: optional string or null`

      When set, this event was cross-posted from a subagent's thread to surface its permission request on the primary thread's stream. Empty on the thread's own events. Informational only: the server routes the matching `user.tool_confirmation` or `user.tool_result` by `tool_use_id`, so clients do not send it back.

  - `BetaManagedAgentsBedrockAgentToolResultEvent object`

    The result of a tool call that the service ran or ended itself, such as a memory tool call, or a built-in tool call that was interrupted or denied. A call that goes to the sandbox normally gets a `user.tool_result` event instead, even when the sandbox does not start or stops answering. Clients cannot send either event.

    - `type: "agent.tool_result"`

    - `id: string`

      Unique identifier for this event.

      pattern: ^sevt_(local_)?01[1-9A-HJ-NP-Za-km-z]{22}$

    - `content: array of BetaManagedAgentsTextBlock or BetaManagedAgentsImageBlock or BetaManagedAgentsDocumentBlock or BetaManagedAgentsSearchResultBlock`

      The result content returned by the tool.

      - `BetaManagedAgentsTextBlock object`

        Regular text content.

      - `BetaManagedAgentsImageBlock object`

        Image content specified directly as base64 data or as a reference via a URL.

      - `BetaManagedAgentsDocumentBlock object`

        Document content, either specified directly as base64 data, as text, or as a reference via a URL.

      - `BetaManagedAgentsSearchResultBlock object`

        A block containing a web search result.

    - `is_error: boolean`

      Whether the tool execution resulted in an error.

    - `processed_at: string or null`

      Timestamp when this event was processed. Null while the result is queued.

      format: date-time

    - `tool_use_id: string`

      The id of the `agent.tool_use` event this result corresponds to.

      pattern: ^sevt_(local_)?01[1-9A-HJ-NP-Za-km-z]{22}$

  - `BetaManagedAgentsAgentThreadMessageReceivedEvent object`

    Delivery event written to the target thread's input stream when an agent-to-agent message arrives.

    - `type: "agent.thread_message_received"`

    - `id: string`

      Unique identifier for this event.

    - `content: array of BetaManagedAgentsTextBlock or BetaManagedAgentsImageBlock or BetaManagedAgentsDocumentBlock or BetaManagedAgentsRedactedBlock`

      Message content blocks.

      - `BetaManagedAgentsTextBlock object`

        Regular text content.

      - `BetaManagedAgentsImageBlock object`

        Image content specified directly as base64 data or as a reference via a URL.

      - `BetaManagedAgentsDocumentBlock object`

        Document content, either specified directly as base64 data, as text, or as a reference via a URL.

      - `BetaManagedAgentsRedactedBlock object`

        Placeholder for content withheld by Anthropic model policy.

    - `from_session_thread_id: string`

      Public `sthr_` ID of the thread that sent the message.

    - `processed_at: string`

      Timestamp when the message was received.

      format: date-time

    - `from_agent_name: optional string or null`

      Name of the callable agent this message came from. Absent when received from the primary agent.

  - `BetaManagedAgentsAgentThreadMessageSentEvent object`

    Observability event emitted to the sender's output stream when an agent-to-agent message is sent.

    - `type: "agent.thread_message_sent"`

    - `id: string`

      Unique identifier for this event.

    - `content: array of BetaManagedAgentsTextBlock or BetaManagedAgentsImageBlock or BetaManagedAgentsDocumentBlock or BetaManagedAgentsRedactedBlock`

      Message content blocks.

      - `BetaManagedAgentsTextBlock object`

        Regular text content.

      - `BetaManagedAgentsImageBlock object`

        Image content specified directly as base64 data or as a reference via a URL.

      - `BetaManagedAgentsDocumentBlock object`

        Document content, either specified directly as base64 data, as text, or as a reference via a URL.

      - `BetaManagedAgentsRedactedBlock object`

        Placeholder for content withheld by Anthropic model policy.

    - `processed_at: string`

      Timestamp when the message was sent.

      format: date-time

    - `to_session_thread_id: string`

      Public `sthr_` ID of the thread the message was sent to.

    - `to_agent_name: optional string or null`

      Name of the callable agent this message was sent to. Absent when sent to the primary agent.

  - `BetaManagedAgentsAgentThreadContextCompactedEvent object`

    Indicates that context compaction (summarization) occurred during the session.

    - `type: "agent.thread_context_compacted"`

    - `id: string`

      Unique identifier for this event.

    - `processed_at: string`

      Timestamp when compaction was processed.

      format: date-time

  - `BetaManagedAgentsBedrockSessionErrorEvent object`

    An error event indicating a problem occurred during session execution.

    - `type: "session.error"`

    - `id: string`

      Unique identifier for this event.

      pattern: ^sevt_(local_)?01[1-9A-HJ-NP-Za-km-z]{22}$

    - `error: BetaManagedAgentsUnknownErrorObject or BetaManagedAgentsModelOverloadedErrorObject or BetaManagedAgentsModelRateLimitedErrorObject or 11 more`

      - `BetaManagedAgentsUnknownErrorObject object`

        An unknown or unexpected error occurred during session execution. A fallback variant; clients that don't recognize a new error code can match on `retry_status` and `message` alone.

        - `type: "unknown_error"`

        - `message: string`

          Human-readable error description.

        - `retry_status: BetaManagedAgentsRetryStatusRetrying or BetaManagedAgentsRetryStatusExhausted or BetaManagedAgentsRetryStatusTerminal`

          What the client should do next.

          - `BetaManagedAgentsRetryStatusRetrying object`

            The server is retrying automatically. Client should wait; the same error type may fire again as retrying, then once as exhausted when the retry budget runs out.

            - `type: "retrying"`

          - `BetaManagedAgentsRetryStatusExhausted object`

            This turn is dead and the session returns to idle. Client may send a new prompt. User messages that the agent has not yet read stay queued for a later turn. If the session has `async_tools` enabled, it can stay `running` with no time limit. The client can send a new prompt before it goes idle, which can end open tool calls. It can also go idle with `requires_action` if a tool call still waits on the client.

            - `type: "exhausted"`

          - `BetaManagedAgentsRetryStatusTerminal object`

            The session encountered a terminal error and will transition to `terminated` state.

            - `type: "terminal"`

      - `BetaManagedAgentsModelOverloadedErrorObject object`

        The model is currently overloaded. Emitted after automatic retries are exhausted.

        - `type: "model_overloaded_error"`

        - `message: string`

          Human-readable error description.

        - `retry_status: BetaManagedAgentsRetryStatusRetrying or BetaManagedAgentsRetryStatusExhausted or BetaManagedAgentsRetryStatusTerminal`

          What the client should do next.

          - `BetaManagedAgentsRetryStatusRetrying object`

            The server is retrying automatically. Client should wait; the same error type may fire again as retrying, then once as exhausted when the retry budget runs out.

          - `BetaManagedAgentsRetryStatusExhausted object`

            This turn is dead and the session returns to idle. Client may send a new prompt. User messages that the agent has not yet read stay queued for a later turn. If the session has `async_tools` enabled, it can stay `running` with no time limit. The client can send a new prompt before it goes idle, which can end open tool calls. It can also go idle with `requires_action` if a tool call still waits on the client.

          - `BetaManagedAgentsRetryStatusTerminal object`

            The session encountered a terminal error and will transition to `terminated` state.

      - `BetaManagedAgentsModelRateLimitedErrorObject object`

        The model request was rate-limited.

        - `type: "model_rate_limited_error"`

        - `message: string`

          Human-readable error description.

        - `retry_status: BetaManagedAgentsRetryStatusRetrying or BetaManagedAgentsRetryStatusExhausted or BetaManagedAgentsRetryStatusTerminal`

          What the client should do next.

          - `BetaManagedAgentsRetryStatusRetrying object`

            The server is retrying automatically. Client should wait; the same error type may fire again as retrying, then once as exhausted when the retry budget runs out.

          - `BetaManagedAgentsRetryStatusExhausted object`

            This turn is dead and the session returns to idle. Client may send a new prompt. User messages that the agent has not yet read stay queued for a later turn. If the session has `async_tools` enabled, it can stay `running` with no time limit. The client can send a new prompt before it goes idle, which can end open tool calls. It can also go idle with `requires_action` if a tool call still waits on the client.

          - `BetaManagedAgentsRetryStatusTerminal object`

            The session encountered a terminal error and will transition to `terminated` state.

      - `BetaManagedAgentsModelRequestFailedErrorObject object`

        A model request failed for a reason other than overload or rate-limiting.

        - `type: "model_request_failed_error"`

        - `message: string`

          Human-readable error description.

        - `retry_status: BetaManagedAgentsRetryStatusRetrying or BetaManagedAgentsRetryStatusExhausted or BetaManagedAgentsRetryStatusTerminal`

          What the client should do next.

          - `BetaManagedAgentsRetryStatusRetrying object`

            The server is retrying automatically. Client should wait; the same error type may fire again as retrying, then once as exhausted when the retry budget runs out.

          - `BetaManagedAgentsRetryStatusExhausted object`

            This turn is dead and the session returns to idle. Client may send a new prompt. User messages that the agent has not yet read stay queued for a later turn. If the session has `async_tools` enabled, it can stay `running` with no time limit. The client can send a new prompt before it goes idle, which can end open tool calls. It can also go idle with `requires_action` if a tool call still waits on the client.

          - `BetaManagedAgentsRetryStatusTerminal object`

            The session encountered a terminal error and will transition to `terminated` state.

      - `BetaManagedAgentsMCPConnectionFailedErrorObject object`

        Failed to connect to an MCP server.

        - `type: "mcp_connection_failed_error"`

        - `mcp_server_name: string`

          Name of the MCP server that failed to connect.

        - `message: string`

          Human-readable error description.

        - `retry_status: BetaManagedAgentsRetryStatusRetrying or BetaManagedAgentsRetryStatusExhausted or BetaManagedAgentsRetryStatusTerminal`

          What the client should do next.

          - `BetaManagedAgentsRetryStatusRetrying object`

            The server is retrying automatically. Client should wait; the same error type may fire again as retrying, then once as exhausted when the retry budget runs out.

          - `BetaManagedAgentsRetryStatusExhausted object`

            This turn is dead and the session returns to idle. Client may send a new prompt. User messages that the agent has not yet read stay queued for a later turn. If the session has `async_tools` enabled, it can stay `running` with no time limit. The client can send a new prompt before it goes idle, which can end open tool calls. It can also go idle with `requires_action` if a tool call still waits on the client.

          - `BetaManagedAgentsRetryStatusTerminal object`

            The session encountered a terminal error and will transition to `terminated` state.

      - `BetaManagedAgentsMCPAuthenticationFailedErrorObject object`

        Authentication to an MCP server failed.

        - `type: "mcp_authentication_failed_error"`

        - `mcp_server_name: string`

          Name of the MCP server that failed authentication.

        - `message: string`

          Human-readable error description.

        - `retry_status: BetaManagedAgentsRetryStatusRetrying or BetaManagedAgentsRetryStatusExhausted or BetaManagedAgentsRetryStatusTerminal`

          What the client should do next.

          - `BetaManagedAgentsRetryStatusRetrying object`

            The server is retrying automatically. Client should wait; the same error type may fire again as retrying, then once as exhausted when the retry budget runs out.

          - `BetaManagedAgentsRetryStatusExhausted object`

            This turn is dead and the session returns to idle. Client may send a new prompt. User messages that the agent has not yet read stay queued for a later turn. If the session has `async_tools` enabled, it can stay `running` with no time limit. The client can send a new prompt before it goes idle, which can end open tool calls. It can also go idle with `requires_action` if a tool call still waits on the client.

          - `BetaManagedAgentsRetryStatusTerminal object`

            The session encountered a terminal error and will transition to `terminated` state.

      - `BetaManagedAgentsToolUseLimitReachedErrorObject object`

        The turn stopped at one of two limits on tool use, not because a request failed. One limit is on tool-use rounds (one model response that calls tools, plus running those tools, is one round). The other is on model responses in a row that each request a single tool call and are cut off by the model's output or context limit before the call is complete. None of those calls runs. `message` states the limit that applied. The thread goes idle with `stop_reason: retries_exhausted` (a child thread then terminates); the next `user.message` starts a new turn. If the session has `async_tools` enabled, the thread can stay `running` first. It can also go idle with `requires_action`, without terminating, if a tool call still waits on the client.

        - `type: "tool_use_limit_reached_error"`

        - `message: string`

          Human-readable error description.

        - `retry_status: BetaManagedAgentsRetryStatusRetrying or BetaManagedAgentsRetryStatusExhausted or BetaManagedAgentsRetryStatusTerminal`

          What the client should do next.

          - `BetaManagedAgentsRetryStatusRetrying object`

            The server is retrying automatically. Client should wait; the same error type may fire again as retrying, then once as exhausted when the retry budget runs out.

          - `BetaManagedAgentsRetryStatusExhausted object`

            This turn is dead and the session returns to idle. Client may send a new prompt. User messages that the agent has not yet read stay queued for a later turn. If the session has `async_tools` enabled, it can stay `running` with no time limit. The client can send a new prompt before it goes idle, which can end open tool calls. It can also go idle with `requires_action` if a tool call still waits on the client.

          - `BetaManagedAgentsRetryStatusTerminal object`

            The session encountered a terminal error and will transition to `terminated` state.

      - `BetaManagedAgentsCompactionLimitReachedErrorObject object`

        The turn stopped because the context was compacted the maximum number of times in a row without the model producing a message or a tool call, not because a request failed. The thread goes idle with `stop_reason: retries_exhausted` (a child thread then terminates); the next `user.message` starts a new turn. If the session has `async_tools` enabled, the thread can stay `running` first. It can also go idle with `requires_action`, without terminating, if a tool call still waits on the client.

        - `type: "compaction_limit_reached_error"`

        - `message: string`

          Human-readable error description.

        - `retry_status: BetaManagedAgentsRetryStatusRetrying or BetaManagedAgentsRetryStatusExhausted or BetaManagedAgentsRetryStatusTerminal`

          What the client should do next.

          - `BetaManagedAgentsRetryStatusRetrying object`

            The server is retrying automatically. Client should wait; the same error type may fire again as retrying, then once as exhausted when the retry budget runs out.

          - `BetaManagedAgentsRetryStatusExhausted object`

            This turn is dead and the session returns to idle. Client may send a new prompt. User messages that the agent has not yet read stay queued for a later turn. If the session has `async_tools` enabled, it can stay `running` with no time limit. The client can send a new prompt before it goes idle, which can end open tool calls. It can also go idle with `requires_action` if a tool call still waits on the client.

          - `BetaManagedAgentsRetryStatusTerminal object`

            The session encountered a terminal error and will transition to `terminated` state.

      - `BetaManagedAgentsS3AccessDeniedErrorObject object`

        S3 refused the sandbox's execution role, or the bucket does not belong to the account that created the session. No tool runs in the sandbox until it starts successfully.

        - `type: "s3_access_denied_error"`

        - `message: string`

          Human-readable error description.

        - `path: string or null`

          The `mount_path` of the entry that failed. Null when it could not be identified.

        - `retry_status: BetaManagedAgentsRetryStatusRetrying or BetaManagedAgentsRetryStatusExhausted or BetaManagedAgentsRetryStatusTerminal`

          What the client should do next. Always `exhausted`. Fix the cause before trying again. This error can end a running turn with the stop reason `retries_exhausted`. To retry, send a new message, which tries the mounts and copies again. Messages the session already accepted are kept, so do not send them again. If the session is already idle, it keeps its stop reason, and no `session.status_idle` event follows.

          - `BetaManagedAgentsRetryStatusRetrying object`

            The server is retrying automatically. Client should wait; the same error type may fire again as retrying, then once as exhausted when the retry budget runs out.

          - `BetaManagedAgentsRetryStatusExhausted object`

            This turn is dead and the session returns to idle. Client may send a new prompt. User messages that the agent has not yet read stay queued for a later turn. If the session has `async_tools` enabled, it can stay `running` with no time limit. The client can send a new prompt before it goes idle, which can end open tool calls. It can also go idle with `requires_action` if a tool call still waits on the client.

          - `BetaManagedAgentsRetryStatusTerminal object`

            The session encountered a terminal error and will transition to `terminated` state.

      - `BetaManagedAgentsS3NotFoundErrorObject object`

        The bucket of a mount, or the object of a copy, does not exist. No tool runs in the sandbox until it starts successfully.

        - `type: "s3_not_found_error"`

        - `message: string`

          Human-readable error description.

        - `path: string or null`

          The `mount_path` of the entry that failed. Null when it could not be identified.

        - `retry_status: BetaManagedAgentsRetryStatusRetrying or BetaManagedAgentsRetryStatusExhausted or BetaManagedAgentsRetryStatusTerminal`

          What the client should do next. Always `exhausted`. Fix the cause before trying again. This error can end a running turn with the stop reason `retries_exhausted`. To retry, send a new message, which tries the mounts and copies again. Messages the session already accepted are kept, so do not send them again. If the session is already idle, it keeps its stop reason, and no `session.status_idle` event follows.

          - `BetaManagedAgentsRetryStatusRetrying object`

            The server is retrying automatically. Client should wait; the same error type may fire again as retrying, then once as exhausted when the retry budget runs out.

          - `BetaManagedAgentsRetryStatusExhausted object`

            This turn is dead and the session returns to idle. Client may send a new prompt. User messages that the agent has not yet read stay queued for a later turn. If the session has `async_tools` enabled, it can stay `running` with no time limit. The client can send a new prompt before it goes idle, which can end open tool calls. It can also go idle with `requires_action` if a tool call still waits on the client.

          - `BetaManagedAgentsRetryStatusTerminal object`

            The session encountered a terminal error and will transition to `terminated` state.

      - `BetaManagedAgentsS3MountErrorObject object`

        A mount failed, and no more specific error type describes the cause. It can also be sent, with a null `path`, when the sandbox is not ready in time. No tool runs in the sandbox until it starts successfully.

        - `type: "s3_mount_error"`

        - `message: string`

          Human-readable error description.

        - `path: string or null`

          The `mount_path` of the entry that failed. Null when it could not be identified.

        - `retry_status: BetaManagedAgentsRetryStatusRetrying or BetaManagedAgentsRetryStatusExhausted or BetaManagedAgentsRetryStatusTerminal`

          What the client should do next. Always `exhausted`. Fix the cause, if there is one, before trying again. This error can end a running turn with the stop reason `retries_exhausted`. To retry, send a new message, which tries the mounts and copies again. Messages the session already accepted are kept, so do not send them again. If the session is already idle, it keeps its stop reason, and no `session.status_idle` event follows. If the sandbox stopped while a tool call was running and the retry fails too, create a new session.

          - `BetaManagedAgentsRetryStatusRetrying object`

            The server is retrying automatically. Client should wait; the same error type may fire again as retrying, then once as exhausted when the retry budget runs out.

          - `BetaManagedAgentsRetryStatusExhausted object`

            This turn is dead and the session returns to idle. Client may send a new prompt. User messages that the agent has not yet read stay queued for a later turn. If the session has `async_tools` enabled, it can stay `running` with no time limit. The client can send a new prompt before it goes idle, which can end open tool calls. It can also go idle with `requires_action` if a tool call still waits on the client.

          - `BetaManagedAgentsRetryStatusTerminal object`

            The session encountered a terminal error and will transition to `terminated` state.

      - `BetaManagedAgentsS3CopyErrorObject object`

        A copy failed, and no more specific error type describes the cause. An object over the `s3_object` size limits is one such cause. No tool runs in the sandbox until it starts successfully.

        - `type: "s3_copy_error"`

        - `message: string`

          Human-readable error description.

        - `path: string or null`

          The `mount_path` of the entry that failed. Null when it could not be identified.

        - `retry_status: BetaManagedAgentsRetryStatusRetrying or BetaManagedAgentsRetryStatusExhausted or BetaManagedAgentsRetryStatusTerminal`

          What the client should do next. Always `exhausted`. Fix the cause before trying again. This error can end a running turn with the stop reason `retries_exhausted`. To retry, send a new message, which tries the mounts and copies again. Messages the session already accepted are kept, so do not send them again. If the session is already idle, it keeps its stop reason, and no `session.status_idle` event follows.

          - `BetaManagedAgentsRetryStatusRetrying object`

            The server is retrying automatically. Client should wait; the same error type may fire again as retrying, then once as exhausted when the retry budget runs out.

          - `BetaManagedAgentsRetryStatusExhausted object`

            This turn is dead and the session returns to idle. Client may send a new prompt. User messages that the agent has not yet read stay queued for a later turn. If the session has `async_tools` enabled, it can stay `running` with no time limit. The client can send a new prompt before it goes idle, which can end open tool calls. It can also go idle with `requires_action` if a tool call still waits on the client.

          - `BetaManagedAgentsRetryStatusTerminal object`

            The session encountered a terminal error and will transition to `terminated` state.

      - `BetaManagedAgentsMountPathConflictErrorObject object`

        The `mount_path` of an `s3_mount` or `s3_object` is at, above, or under a mount the sandbox already holds. An `s3_object` under storage kept for this session alone, such as AgentCore session storage, is not a conflict. A retry cannot clear the conflict: create a new session with another path, or change the sandbox.

        - `type: "mount_path_conflict_error"`

        - `message: string`

          Human-readable error description.

        - `path: string or null`

          The `mount_path` of the entry that failed. Null when it could not be identified.

        - `retry_status: BetaManagedAgentsRetryStatusRetrying or BetaManagedAgentsRetryStatusExhausted or BetaManagedAgentsRetryStatusTerminal`

          What the client should do next. Always `exhausted`. Create a new session with another path, or change the sandbox. This error can end a running turn with the stop reason `retries_exhausted`. If the session is already idle, it keeps its stop reason, and no `session.status_idle` event follows.

          - `BetaManagedAgentsRetryStatusRetrying object`

            The server is retrying automatically. Client should wait; the same error type may fire again as retrying, then once as exhausted when the retry budget runs out.

          - `BetaManagedAgentsRetryStatusExhausted object`

            This turn is dead and the session returns to idle. Client may send a new prompt. User messages that the agent has not yet read stay queued for a later turn. If the session has `async_tools` enabled, it can stay `running` with no time limit. The client can send a new prompt before it goes idle, which can end open tool calls. It can also go idle with `requires_action` if a tool call still waits on the client.

          - `BetaManagedAgentsRetryStatusTerminal object`

            The session encountered a terminal error and will transition to `terminated` state.

      - `BetaManagedAgentsWorkingDirectoryErrorObject object`

        `working_directory` does not exist, and the user the session's tools run as may not create it. A retry cannot clear it: create a new session with another path, or change the sandbox.

        - `type: "working_directory_error"`

        - `message: string`

          Human-readable error description.

        - `path: string or null`

          The session's `working_directory`. Null when it could not be identified.

        - `retry_status: BetaManagedAgentsRetryStatusRetrying or BetaManagedAgentsRetryStatusExhausted or BetaManagedAgentsRetryStatusTerminal`

          What the client should do next. Always `exhausted`. Create a new session with another path, or change the sandbox. This error can end a running turn with the stop reason `retries_exhausted`. If the session is already idle, it keeps its stop reason, and no `session.status_idle` event follows.

          - `BetaManagedAgentsRetryStatusRetrying object`

            The server is retrying automatically. Client should wait; the same error type may fire again as retrying, then once as exhausted when the retry budget runs out.

          - `BetaManagedAgentsRetryStatusExhausted object`

            This turn is dead and the session returns to idle. Client may send a new prompt. User messages that the agent has not yet read stay queued for a later turn. If the session has `async_tools` enabled, it can stay `running` with no time limit. The client can send a new prompt before it goes idle, which can end open tool calls. It can also go idle with `requires_action` if a tool call still waits on the client.

          - `BetaManagedAgentsRetryStatusTerminal object`

            The session encountered a terminal error and will transition to `terminated` state.

    - `processed_at: string`

      Timestamp when the error occurred.

      format: date-time

  - `BetaManagedAgentsSessionStatusRescheduledEvent object`

    Indicates the session is recovering from an error state and is rescheduled for execution.

    - `type: "session.status_rescheduled"`

    - `id: string`

      Unique identifier for this event.

    - `processed_at: string`

      Timestamp of status change.

      format: date-time

  - `BetaManagedAgentsSessionStatusRunningEvent object`

    Indicates the session is actively running and the agent is working.

    - `type: "session.status_running"`

    - `id: string`

      Unique identifier for this event.

    - `processed_at: string`

      Timestamp of status change.

      format: date-time

  - `BetaManagedAgentsSessionStatusIdleEvent object`

    Indicates the agent has paused and is awaiting user input.

    - `type: "session.status_idle"`

    - `id: string`

      Unique identifier for this event.

    - `processed_at: string`

      Timestamp of status change.

      format: date-time

    - `stop_details: BetaManagedAgentsSessionRefusalStopDetails or null`

      Structured information about why the session stopped. `null` when there is nothing more to report.

      - `type: "refusal"`

      - `category: "cyber" or "bio" or "frontier_llm" or 3 more or null`

        The policy category that triggered the refusal, or `null` when there is no named category. New values can be added over time.

        - `"cyber"`

        - `"bio"`

        - `"frontier_llm"`

        - `"reasoning_extraction"`

        - `"general_harms"`

        - `"cryptanalysis"`

      - `explanation: string or null`

        Human-readable explanation of the refusal, or `null` when none is available. The wording can change, so do not parse it.

    - `stop_reason: BetaManagedAgentsSessionEndTurn or BetaManagedAgentsSessionRequiresAction or BetaManagedAgentsSessionRetriesExhausted or 2 more`

      - `BetaManagedAgentsSessionEndTurn object`

        The agent completed its turn naturally and is ready for the next user message.

        - `type: "end_turn"`

      - `BetaManagedAgentsSessionRequiresAction object`

        The agent is idle waiting on one or more blocking user-input events (tool confirmation, custom tool result, etc.). Resolving all of them transitions the session back to running. If the session has `async_tools` enabled, it can also go back to running after some of them are resolved, after an accepted `user.message`, or with no input from the client.

        - `type: "requires_action"`

        - `event_ids: array of string`

          The ids of events the agent is blocked on. Resolving fewer than all re-emits `session.status_idle` with the remainder. If the session has `async_tools` enabled, it can go to `running` first, and the next idle event can list other ids. Several idle events can list the same id, so execute each call only once.

      - `BetaManagedAgentsSessionRetriesExhausted object`

        The turn ended because repeated errors exhausted the retry budget or an error escalated to `retry_status: 'exhausted'`.

        - `type: "retries_exhausted"`

      - `BetaManagedAgentsSessionBudgetReached object`

        The agent stopped because the session's tracked list cost reached its budget, or because its usage includes a model with no list price (which the budget cannot measure). Raise the budget to continue — or, if raising is rejected because a model has no list price, remove the budget.

        - `type: "budget_reached"`

      - `BetaManagedAgentsSessionRefusal object`

        The turn ended because the model's response was refused, for example by a safety classifier.

        - `type: "refusal"`

  - `BetaManagedAgentsSessionStatusTerminatedEvent object`

    Indicates the session has terminated, either due to an error or completion.

    - `type: "session.status_terminated"`

    - `id: string`

      Unique identifier for this event.

    - `processed_at: string`

      Timestamp of status change.

      format: date-time

  - `BetaManagedAgentsSessionThreadCreatedEvent object`

    Emitted when a child thread is created. Written to the parent thread's output stream so clients observing the session see child creation.

    - `type: "session.thread_created"`

    - `id: string`

      Unique identifier for this event.

    - `agent_name: string`

      Name of the callable agent the thread runs.

    - `processed_at: string`

      Timestamp when the thread was created.

      format: date-time

    - `session_thread_id: string`

      Public `sthr_` ID of the newly created thread.

    - `workflow_run_id: string or null`

      Identifier of the workflow run that created the thread, or `null` for any other thread.

  - `BetaManagedAgentsSessionThreadStatusRunningEvent object`

    A session thread has begun executing. Emitted on the thread's own stream and cross-posted to the primary stream for child threads.

    - `type: "session.thread_status_running"`

    - `id: string`

      Unique identifier for this event.

    - `agent_name: string`

      Name of the agent the thread runs.

    - `processed_at: string`

      Timestamp of the status transition.

      format: date-time

    - `session_thread_id: string`

      Public sthr_ ID of the thread that started running.

  - `BetaManagedAgentsSessionThreadStatusIdleEvent object`

    A session thread has yielded and is awaiting input. Emitted on the thread's own stream and cross-posted to the primary stream for child threads.

    - `type: "session.thread_status_idle"`

    - `id: string`

      Unique identifier for this event.

    - `agent_name: string`

      Name of the agent the thread runs.

    - `processed_at: string`

      Timestamp of the status transition.

      format: date-time

    - `session_thread_id: string`

      Public sthr_ ID of the thread that went idle.

    - `stop_details: BetaManagedAgentsSessionRefusalStopDetails or null`

      Structured information about why the thread stopped. `null` when there is nothing more to report.

    - `stop_reason: BetaManagedAgentsSessionEndTurn or BetaManagedAgentsSessionRequiresAction or BetaManagedAgentsSessionRetriesExhausted or 2 more`

      - `BetaManagedAgentsSessionEndTurn object`

        The agent completed its turn naturally and is ready for the next user message.

      - `BetaManagedAgentsSessionRequiresAction object`

        The agent is idle waiting on one or more blocking user-input events (tool confirmation, custom tool result, etc.). Resolving all of them transitions the session back to running. If the session has `async_tools` enabled, it can also go back to running after some of them are resolved, after an accepted `user.message`, or with no input from the client.

      - `BetaManagedAgentsSessionRetriesExhausted object`

        The turn ended because repeated errors exhausted the retry budget or an error escalated to `retry_status: 'exhausted'`.

      - `BetaManagedAgentsSessionBudgetReached object`

        The agent stopped because the session's tracked list cost reached its budget, or because its usage includes a model with no list price (which the budget cannot measure). Raise the budget to continue — or, if raising is rejected because a model has no list price, remove the budget.

      - `BetaManagedAgentsSessionRefusal object`

        The turn ended because the model's response was refused, for example by a safety classifier.

  - `BetaManagedAgentsSessionThreadStatusTerminatedEvent object`

    A session thread has terminated and will accept no further input. Emitted on the thread's own stream and cross-posted to the primary stream for child threads.

    - `type: "session.thread_status_terminated"`

    - `id: string`

      Unique identifier for this event.

    - `agent_name: string`

      Name of the agent the thread runs.

    - `processed_at: string`

      Timestamp of the status transition.

      format: date-time

    - `session_thread_id: string`

      Public sthr_ ID of the thread that terminated.

  - `BetaManagedAgentsSessionThreadStatusRescheduledEvent object`

    A session thread hit a transient error and is retrying automatically. Emitted on the thread's own stream and cross-posted to the primary stream for child threads.

    - `type: "session.thread_status_rescheduled"`

    - `id: string`

      Unique identifier for this event.

    - `agent_name: string`

      Name of the agent the thread runs.

    - `processed_at: string`

      Timestamp of the status transition.

      format: date-time

    - `session_thread_id: string`

      Public sthr_ ID of the thread that is retrying.

  - `BetaManagedAgentsBedrockSessionUpdatedEvent object`

    Emitted when a session update changed at least one field. The new configuration applies from the next turn.

    - `type: "session.updated"`

    - `id: string`

      Unique identifier for this event.

      pattern: ^sevt_(local_)?01[1-9A-HJ-NP-Za-km-z]{22}$

    - `processed_at: string`

      Timestamp when the update was applied.

      format: date-time

    - `sent_by: BetaManagedAgentsCallerIdentity or null`

      The caller that made the update. Null when none was recorded.

    - `agent: optional BetaManagedAgentsBedrockSessionAgent`

      The session's effective agent configuration after the update. Present only when the update changed `agent` (tools or mcp_servers); when present it is the full materialised snapshot, not a diff.

      - `type: "agent"`

      - `id: string`

        Unique identifier of the agent.

      - `description: string or null`

        Description of what the agent does. Null if unset.

      - `mcp_servers: array of BetaManagedAgentsGatewayMCPServer`

        MCP servers the agent connects to.

        - `BetaManagedAgentsAWSAgentCoreGatewayMCPServer object`

          MCP server connection through an Amazon Bedrock AgentCore gateway as returned in API responses.

          - `type: "aws_agentcore_gateway"`

          - `gateway_arn: string`

            ARN of the gateway.

          - `name: string`

            Unique name of this server, referenced by mcp_toolset configurations.

      - `model: BetaManagedAgentsModelConfig`

        Model the agent uses.

        - `id: BetaManagedAgentsModel`

          The model that will power your agent.

          See [models](https://docs.anthropic.com/en/docs/models-overview) for additional details and options.

          - `"claude-opus-5-6"`

            Powerful intelligence for coding, knowledge work, and long-running agents

          - `"claude-sonnet-5-6"`

            Efficient model for coding and agents

          - `"claude-fable-5-2"`

            Built for the most ambitious work in coding, enterprise workflows, and the sciences

          - `"claude-haiku-5-5"`

            Fastest model for high-volume, real-time tasks

          - `"claude-sonnet-5-5"`

            Efficient model for coding and agents

          - `"claude-opus-5-5"`

            Powerful intelligence for coding, knowledge work, and long-running agents

          - `"claude-fable-5-1"`

            Frontier intelligence for ambitious tasks across coding, scientific discovery, and enterprise workflows

          - `"claude-sonnet-5"`

            Efficient model for coding and agents

          - `"claude-fable-5"`

            Next generation of intelligence for the hardest knowledge work and coding problems

          - `"claude-opus-5"`

            Powerful intelligence for long-running agents and coding

          - `"claude-opus-4-8"`

            Powerful intelligence for long-running agents and coding

          - `"claude-opus-4-7"`

            Powerful intelligence for long-running agents and coding

          - `"claude-opus-4-6"`

            Powerful intelligence for long-running agents and coding

          - `"claude-sonnet-4-6"`

            Best combination of speed and intelligence

          - `"claude-haiku-4-5"`

          - `"claude-haiku-4-5-20251001"`

          - `"claude-opus-4-5"`

            **Deprecated**: Will reach end-of-life on January 22, 2027. Please migrate to claude-opus-5-5. Visit https://docs.anthropic.com/en/docs/resources/model-deprecations for more information.

            Powerful intelligence for long-running agents and coding

          - `"claude-opus-4-5-20251101"`

            **Deprecated**: Will reach end-of-life on January 22, 2027. Please migrate to claude-opus-5-5. Visit https://docs.anthropic.com/en/docs/resources/model-deprecations for more information.

            Powerful intelligence for long-running agents and coding

          - `string`

        - `effort: optional BetaManagedAgentsEffortLow or BetaManagedAgentsEffortMedium or BetaManagedAgentsEffortHigh or 2 more`

          How hard Claude works on each inference call. One of `low`, `medium`, `high`, `xhigh`, `max`. Always present; resolved to the per-model default at save time when not supplied.

          - `BetaManagedAgentsEffortLow object`

            Low effort. Favors latency over reasoning depth.

            - `type: "low"`

          - `BetaManagedAgentsEffortMedium object`

            Medium effort. Balances latency and reasoning depth.

            - `type: "medium"`

          - `BetaManagedAgentsEffortHigh object`

            High effort. Favors reasoning depth.

            - `type: "high"`

          - `BetaManagedAgentsEffortXHigh object`

            Extra-high effort. Not all models accept this level.

            - `type: "xhigh"`

          - `BetaManagedAgentsEffortMax object`

            Maximum effort. Favors reasoning depth over latency.

            - `type: "max"`

        - `inference_geo: optional string`

          Geographic region for model inference. When unset, requests fall through to the workspace's default_inference_geo.

        - `speed: optional "standard" or "fast"`

          Inference speed mode. `fast` provides significantly faster output token generation at premium pricing. Defaults to `standard`. Not all models support `fast`; invalid combinations are rejected at create time.

          - `"standard"`

          - `"fast"`

      - `multiagent: BetaManagedAgentsBedrockSessionMultiagent or null`

        Resolved multiagent orchestration configuration. Null when the agent is single-threaded.

        - `BetaManagedAgentsBedrockSessionMultiagentCoordinator object`

          Resolved coordinator topology with full agent definitions for each roster member.

          - `type: "coordinator"`

          - `agents: array of BetaManagedAgentsBedrockSessionRosterEntry`

            Full `agent` definitions the coordinator may spawn as session threads.

            - `BetaManagedAgentsBedrockSessionThreadAgent object`

              Resolved `agent` definition for a single `session_thread` on Amazon Bedrock. Snapshot of the agent at thread creation time. The multiagent roster is not repeated here; read it from the session's `agent`.

              - `type: "agent"`

              - `id: string`

                Unique identifier of the agent.

              - `description: string or null`

                Description of what the agent does. Null if unset.

              - `mcp_servers: array of BetaManagedAgentsGatewayMCPServer`

                MCP servers the agent connects to.

                - `BetaManagedAgentsAWSAgentCoreGatewayMCPServer object`

                  MCP server connection through an Amazon Bedrock AgentCore gateway as returned in API responses.

              - `model: BetaManagedAgentsModelConfig`

                Model the agent uses.

              - `name: string`

                Human-readable name of the agent.

              - `skills: array of BetaManagedAgentsSandboxSkill`

                Folders of skills available to the agent, with `{session_id}` filled in.

                - `BetaManagedAgentsSandboxPathSkill object`

                  A folder in the session's sandbox that contains skills, as returned in API responses.

                  - `type: "sandbox_path"`

                  - `path: string`

                    Absolute path of the folder.

                - `BetaManagedAgentsS3MountSkill object`

                  An S3 folder that contains skills, as returned in API responses.

                  - `type: "s3_mount"`

                  - `mount_path: string`

                    Where the folder is mounted in the sandbox.

                  - `region: string`

                    AWS Region of the bucket.

                  - `s3_uri: string`

                    The S3 folder, with exactly one trailing `/`. `{session_id}` is returned as written.

              - `system: string or null`

                System prompt. Null if unset.

              - `tools: array of BetaManagedAgentsBedrockAgentTool`

                Tool configurations available to the agent.

                - `BetaManagedAgentsAgentToolset20260401 object`

                  - `type: "agent_toolset_20260401"`

                  - `configs: array of BetaManagedAgentsAgentToolConfig`

                    - `BetaManagedAgentsBashToolConfig object`

                      Configuration for the bash tool.

                      - `type: "bash"`

                      - `enabled: boolean`

                      - `name: "bash"`

                      - `permission_policy: BetaManagedAgentsAlwaysAllowPolicy or BetaManagedAgentsAlwaysAskPolicy or BetaManagedAgentsAutoPolicy`

                        Permission policy for tool execution.

                        - `BetaManagedAgentsAlwaysAllowPolicy object`

                          Tool calls are automatically approved without user confirmation.

                          - `type: "always_allow"`

                        - `BetaManagedAgentsAlwaysAskPolicy object`

                          Tool calls require user confirmation before execution.

                          - `type: "always_ask"`

                        - `BetaManagedAgentsAutoPolicy object`

                          The server decides each tool call individually: it judges, from the tool, its input, and the session content so far, whether the call is safe to execute or high-risk, and evaluates it to allow when judged safe and to deny when judged high-risk. A call the server cannot reach a judgement on evaluates to ask, or for some causes to deny, for example when the organization is out of credits or has reached a spend limit.

                          - `type: "auto"`

                    - `BetaManagedAgentsEditToolConfig object`

                      Configuration for the edit tool.

                      - `type: "edit"`

                      - `enabled: boolean`

                      - `name: "edit"`

                      - `permission_policy: BetaManagedAgentsAlwaysAllowPolicy or BetaManagedAgentsAlwaysAskPolicy or BetaManagedAgentsAutoPolicy`

                        Permission policy for tool execution.

                        - `BetaManagedAgentsAlwaysAllowPolicy object`

                          Tool calls are automatically approved without user confirmation.

                        - `BetaManagedAgentsAlwaysAskPolicy object`

                          Tool calls require user confirmation before execution.

                        - `BetaManagedAgentsAutoPolicy object`

                          The server decides each tool call individually: it judges, from the tool, its input, and the session content so far, whether the call is safe to execute or high-risk, and evaluates it to allow when judged safe and to deny when judged high-risk. A call the server cannot reach a judgement on evaluates to ask, or for some causes to deny, for example when the organization is out of credits or has reached a spend limit.

                    - `BetaManagedAgentsReadToolConfig object`

                      Configuration for the read tool.

                      - `type: "read"`

                      - `enabled: boolean`

                      - `name: "read"`

                      - `permission_policy: BetaManagedAgentsAlwaysAllowPolicy or BetaManagedAgentsAlwaysAskPolicy or BetaManagedAgentsAutoPolicy`

                        Permission policy for tool execution.

                        - `BetaManagedAgentsAlwaysAllowPolicy object`

                          Tool calls are automatically approved without user confirmation.

                        - `BetaManagedAgentsAlwaysAskPolicy object`

                          Tool calls require user confirmation before execution.

                        - `BetaManagedAgentsAutoPolicy object`

                          The server decides each tool call individually: it judges, from the tool, its input, and the session content so far, whether the call is safe to execute or high-risk, and evaluates it to allow when judged safe and to deny when judged high-risk. A call the server cannot reach a judgement on evaluates to ask, or for some causes to deny, for example when the organization is out of credits or has reached a spend limit.

                    - `BetaManagedAgentsWriteToolConfig object`

                      Configuration for the write tool.

                      - `type: "write"`

                      - `enabled: boolean`

                      - `name: "write"`

                      - `permission_policy: BetaManagedAgentsAlwaysAllowPolicy or BetaManagedAgentsAlwaysAskPolicy or BetaManagedAgentsAutoPolicy`

                        Permission policy for tool execution.

                        - `BetaManagedAgentsAlwaysAllowPolicy object`

                          Tool calls are automatically approved without user confirmation.

                        - `BetaManagedAgentsAlwaysAskPolicy object`

                          Tool calls require user confirmation before execution.

                        - `BetaManagedAgentsAutoPolicy object`

                          The server decides each tool call individually: it judges, from the tool, its input, and the session content so far, whether the call is safe to execute or high-risk, and evaluates it to allow when judged safe and to deny when judged high-risk. A call the server cannot reach a judgement on evaluates to ask, or for some causes to deny, for example when the organization is out of credits or has reached a spend limit.

                    - `BetaManagedAgentsGlobToolConfig object`

                      Configuration for the glob tool.

                      - `type: "glob"`

                      - `enabled: boolean`

                      - `name: "glob"`

                      - `permission_policy: BetaManagedAgentsAlwaysAllowPolicy or BetaManagedAgentsAlwaysAskPolicy or BetaManagedAgentsAutoPolicy`

                        Permission policy for tool execution.

                        - `BetaManagedAgentsAlwaysAllowPolicy object`

                          Tool calls are automatically approved without user confirmation.

                        - `BetaManagedAgentsAlwaysAskPolicy object`

                          Tool calls require user confirmation before execution.

                        - `BetaManagedAgentsAutoPolicy object`

                          The server decides each tool call individually: it judges, from the tool, its input, and the session content so far, whether the call is safe to execute or high-risk, and evaluates it to allow when judged safe and to deny when judged high-risk. A call the server cannot reach a judgement on evaluates to ask, or for some causes to deny, for example when the organization is out of credits or has reached a spend limit.

                    - `BetaManagedAgentsGrepToolConfig object`

                      Configuration for the grep tool.

                      - `type: "grep"`

                      - `enabled: boolean`

                      - `name: "grep"`

                      - `permission_policy: BetaManagedAgentsAlwaysAllowPolicy or BetaManagedAgentsAlwaysAskPolicy or BetaManagedAgentsAutoPolicy`

                        Permission policy for tool execution.

                        - `BetaManagedAgentsAlwaysAllowPolicy object`

                          Tool calls are automatically approved without user confirmation.

                        - `BetaManagedAgentsAlwaysAskPolicy object`

                          Tool calls require user confirmation before execution.

                        - `BetaManagedAgentsAutoPolicy object`

                          The server decides each tool call individually: it judges, from the tool, its input, and the session content so far, whether the call is safe to execute or high-risk, and evaluates it to allow when judged safe and to deny when judged high-risk. A call the server cannot reach a judgement on evaluates to ask, or for some causes to deny, for example when the organization is out of credits or has reached a spend limit.

                    - `BetaManagedAgentsWebFetchToolConfig object`

                      Configuration for the web_fetch tool.

                      - `type: "web_fetch"`

                      - `enabled: boolean`

                      - `name: "web_fetch"`

                      - `permission_policy: BetaManagedAgentsAlwaysAllowPolicy or BetaManagedAgentsAlwaysAskPolicy or BetaManagedAgentsAutoPolicy`

                        Permission policy for tool execution.

                        - `BetaManagedAgentsAlwaysAllowPolicy object`

                          Tool calls are automatically approved without user confirmation.

                        - `BetaManagedAgentsAlwaysAskPolicy object`

                          Tool calls require user confirmation before execution.

                        - `BetaManagedAgentsAutoPolicy object`

                          The server decides each tool call individually: it judges, from the tool, its input, and the session content so far, whether the call is safe to execute or high-risk, and evaluates it to allow when judged safe and to deny when judged high-risk. A call the server cannot reach a judgement on evaluates to ask, or for some causes to deny, for example when the organization is out of credits or has reached a spend limit.

                      - `url_sources: BetaManagedAgentsWebFetchURLSources or null`

                        Which sources contribute URLs the tool may fetch, always in the object form. Null when not set, which allows every source.

                        - `client_tool_results: BetaManagedAgentsWebFetchURLSourceToolFilter or null`

                          Which custom tools' results contribute URLs that may be fetched. Null when not set, which allows every custom tool's results.

                          - `BetaManagedAgentsWebFetchURLSourceAll object`

                            Every URL from this source may be fetched. This is the default.

                            - `type: "all"`

                          - `BetaManagedAgentsWebFetchURLSourceNone object`

                            This source contributes no URLs that may be fetched.

                            - `type: "none"`

                          - `BetaManagedAgentsWebFetchURLSourceOnly object`

                            Only the named tools' results contribute URLs that may be fetched.

                            - `type: "only"`

                            - `tools: array of BetaManagedAgentsWebFetchURLSourceToolReference`

                              The tools whose results contribute. Between 1 and 128 entries, each with a different name. An empty list is rejected; use "none" to allow no tool's results.

                              - `type: "tool_reference"`

                                Must be "tool_reference".

                              - `name: string`

                                Name of the tool. Compared exactly, so upper and lower case letters are different.

                                minLength: 1, maxLength: 128

                          - `BetaManagedAgentsWebFetchURLSourceExcept object`

                            Every tool's results contribute URLs that may be fetched, except the named tools' results.

                            - `type: "except"`

                            - `tools: array of BetaManagedAgentsWebFetchURLSourceToolReference`

                              The tools whose results do not contribute. Between 1 and 128 entries, each with a different name. An empty list is rejected; use "all" to leave out no tool's results.

                              - `type: "tool_reference"`

                                Must be "tool_reference".

                              - `name: string`

                                Name of the tool. Compared exactly, so upper and lower case letters are different.

                                minLength: 1, maxLength: 128

                        - `server_tool_results: BetaManagedAgentsWebFetchURLSourceToolFilter or null`

                          Which of the web_search and web_fetch tools' results contribute URLs that may be fetched. Null when not set, which allows both.

                        - `user_input: BetaManagedAgentsWebFetchURLSourceUserInput or null`

                          Whether URLs in the text of user messages may be fetched. Null when not set, which allows them.

                          - `BetaManagedAgentsWebFetchURLSourceAll object`

                            Every URL from this source may be fetched. This is the default.

                          - `BetaManagedAgentsWebFetchURLSourceNone object`

                            This source contributes no URLs that may be fetched.

                      - `allowed_domains: optional array of string`

                      - `blocked_domains: optional array of string`

                      - `max_content_tokens: optional number or null`

                        format: int32

                    - `BetaManagedAgentsWebSearchToolConfig object`

                      Configuration for the web_search tool.

                      - `type: "web_search"`

                      - `enabled: boolean`

                      - `name: "web_search"`

                      - `permission_policy: BetaManagedAgentsAlwaysAllowPolicy or BetaManagedAgentsAlwaysAskPolicy or BetaManagedAgentsAutoPolicy`

                        Permission policy for tool execution.

                        - `BetaManagedAgentsAlwaysAllowPolicy object`

                          Tool calls are automatically approved without user confirmation.

                        - `BetaManagedAgentsAlwaysAskPolicy object`

                          Tool calls require user confirmation before execution.

                        - `BetaManagedAgentsAutoPolicy object`

                          The server decides each tool call individually: it judges, from the tool, its input, and the session content so far, whether the call is safe to execute or high-risk, and evaluates it to allow when judged safe and to deny when judged high-risk. A call the server cannot reach a judgement on evaluates to ask, or for some causes to deny, for example when the organization is out of credits or has reached a spend limit.

                      - `allowed_domains: optional array of string`

                      - `blocked_domains: optional array of string`

                      - `user_location: optional BetaManagedAgentsUserLocation or null`

                        Approximate user location for search result localization.

                        - `type: "approximate"`

                          Location precision. Only "approximate" is supported.

                        - `city: optional string or null`

                          City name.

                          minLength: 1, maxLength: 255

                        - `country: optional string or null`

                          Two-letter ISO 3166-1 country code, uppercase.

                          pattern: ^[A-Z]{2}$

                        - `region: optional string or null`

                          Region or state name.

                          minLength: 1, maxLength: 255

                        - `timezone: optional string or null`

                          IANA timezone identifier, e.g. "America/Los_Angeles".

                          minLength: 1, maxLength: 255

                  - `default_config: BetaManagedAgentsAgentToolsetDefaultConfig`

                    Resolved default configuration for agent tools.

                    - `enabled: boolean`

                    - `permission_policy: BetaManagedAgentsAlwaysAllowPolicy or BetaManagedAgentsAlwaysAskPolicy or BetaManagedAgentsAutoPolicy`

                      Permission policy for tool execution.

                      - `BetaManagedAgentsAlwaysAllowPolicy object`

                        Tool calls are automatically approved without user confirmation.

                      - `BetaManagedAgentsAlwaysAskPolicy object`

                        Tool calls require user confirmation before execution.

                      - `BetaManagedAgentsAutoPolicy object`

                        The server decides each tool call individually: it judges, from the tool, its input, and the session content so far, whether the call is safe to execute or high-risk, and evaluates it to allow when judged safe and to deny when judged high-risk. A call the server cannot reach a judgement on evaluates to ask, or for some causes to deny, for example when the organization is out of credits or has reached a spend limit.

                - `BetaManagedAgentsMCPToolset object`

                  - `type: "mcp_toolset"`

                  - `configs: array of BetaManagedAgentsMCPToolConfig`

                    - `enabled: boolean`

                    - `name: string`

                    - `permission_policy: BetaManagedAgentsAlwaysAllowPolicy or BetaManagedAgentsAlwaysAskPolicy or BetaManagedAgentsAutoPolicy`

                      Permission policy for tool execution.

                      - `BetaManagedAgentsAlwaysAllowPolicy object`

                        Tool calls are automatically approved without user confirmation.

                      - `BetaManagedAgentsAlwaysAskPolicy object`

                        Tool calls require user confirmation before execution.

                      - `BetaManagedAgentsAutoPolicy object`

                        The server decides each tool call individually: it judges, from the tool, its input, and the session content so far, whether the call is safe to execute or high-risk, and evaluates it to allow when judged safe and to deny when judged high-risk. A call the server cannot reach a judgement on evaluates to ask, or for some causes to deny, for example when the organization is out of credits or has reached a spend limit.

                  - `default_config: BetaManagedAgentsMCPToolsetDefaultConfig`

                    Resolved default configuration for all tools from an MCP server.

                    - `enabled: boolean`

                    - `permission_policy: BetaManagedAgentsAlwaysAllowPolicy or BetaManagedAgentsAlwaysAskPolicy or BetaManagedAgentsAutoPolicy`

                      Permission policy for tool execution.

                      - `BetaManagedAgentsAlwaysAllowPolicy object`

                        Tool calls are automatically approved without user confirmation.

                      - `BetaManagedAgentsAlwaysAskPolicy object`

                        Tool calls require user confirmation before execution.

                      - `BetaManagedAgentsAutoPolicy object`

                        The server decides each tool call individually: it judges, from the tool, its input, and the session content so far, whether the call is safe to execute or high-risk, and evaluates it to allow when judged safe and to deny when judged high-risk. A call the server cannot reach a judgement on evaluates to ask, or for some causes to deny, for example when the organization is out of credits or has reached a spend limit.

                  - `mcp_server_name: string`

                - `BetaManagedAgentsCustomTool object`

                  A custom tool as returned in API responses.

                  - `type: "custom"`

                  - `description: string`

                  - `input_schema: BetaManagedAgentsCustomToolInputSchema`

                    JSON Schema for custom tool input parameters.

                    - `type: "object"`

                    - `properties: optional map[unknown] or null`

                    - `required: optional array of string or null`

                  - `name: string`

                  - `permission_policy: optional BetaManagedAgentsAlwaysAllowPolicy or BetaManagedAgentsAlwaysAskPolicy or BetaManagedAgentsAutoPolicy`

                    Permission policy for this tool. Can be absent when none was set, which means always_allow.

                    - `BetaManagedAgentsAlwaysAllowPolicy object`

                      Tool calls are automatically approved without user confirmation.

                    - `BetaManagedAgentsAlwaysAskPolicy object`

                      Tool calls require user confirmation before execution.

                    - `BetaManagedAgentsAutoPolicy object`

                      The server decides each tool call individually: it judges, from the tool, its input, and the session content so far, whether the call is safe to execute or high-risk, and evaluates it to allow when judged safe and to deny when judged high-risk. A call the server cannot reach a judgement on evaluates to ask, or for some causes to deny, for example when the organization is out of credits or has reached a spend limit.

                - `BetaManagedAgentsMemoryToolset20261030 object`

                  The memory toolset of an agent, with every default filled in.

                  - `type: "memory_toolset_20261030"`

                  - `configs: array of BetaManagedAgentsMemoryToolConfig`

                    The entries the request sent, in its order. Empty if it sent none.

                    - `type: BetaManagedAgentsMemoryToolName`

                      The same value as `name`.

                      - `"memory_list"`

                      - `"memory_read"`

                      - `"memory_search"`

                      - `"memory_write"`

                      - `"memory_str_replace"`

                      - `"memory_append"`

                      - `"memory_delete"`

                    - `enabled: boolean`

                    - `name: BetaManagedAgentsMemoryToolName`

                      Memory tool identifier. `memory_list`, `memory_read` and `memory_search` read. `memory_write`, `memory_str_replace`, `memory_append` and `memory_delete` write.

                    - `permission_policy: BetaManagedAgentsAlwaysAllowPolicy or BetaManagedAgentsAlwaysAskPolicy or BetaManagedAgentsAutoPolicy`

                      Permission policy for tool execution.

                      - `BetaManagedAgentsAlwaysAllowPolicy object`

                        Tool calls are automatically approved without user confirmation.

                      - `BetaManagedAgentsAlwaysAskPolicy object`

                        Tool calls require user confirmation before execution.

                      - `BetaManagedAgentsAutoPolicy object`

                        The server decides each tool call individually: it judges, from the tool, its input, and the session content so far, whether the call is safe to execute or high-risk, and evaluates it to allow when judged safe and to deny when judged high-risk. A call the server cannot reach a judgement on evaluates to ask, or for some causes to deny, for example when the organization is out of credits or has reached a spend limit.

                  - `default_config: BetaManagedAgentsAgentToolsetDefaultConfig`

                    Resolved default configuration for agent tools.

              - `version: number`

                Version of the agent the snapshot was taken from.

                format: int32

      - `name: string`

        Human-readable name of the agent.

      - `skills: array of BetaManagedAgentsSandboxSkill`

        Folders of skills available to the agent, with `{session_id}` filled in.

        - `BetaManagedAgentsSandboxPathSkill object`

          A folder in the session's sandbox that contains skills, as returned in API responses.

        - `BetaManagedAgentsS3MountSkill object`

          An S3 folder that contains skills, as returned in API responses.

      - `system: string or null`

        System prompt. Null if unset.

      - `tools: array of BetaManagedAgentsBedrockAgentTool`

        Tool configurations available to the agent.

        - `BetaManagedAgentsAgentToolset20260401 object`

        - `BetaManagedAgentsMCPToolset object`

        - `BetaManagedAgentsCustomTool object`

          A custom tool as returned in API responses.

        - `BetaManagedAgentsMemoryToolset20261030 object`

          The memory toolset of an agent, with every default filled in.

      - `version: number`

        Version of the agent the session was created from.

        format: int32

    - `budget: optional BetaManagedAgentsBudgetLimit or null`

      The session's budget after the update: the new budget when set or replaced, or null when the update removed it. Present only when the update changed the budget.

      - `type: "limit"`

      - `max_list_cost: BetaMonetaryAmount`

        Maximum list cost the session may accrue. List price is used regardless of any negotiated discount, so the cap fires at or before the actual charge.

        - `amount: string`

          Amount in minor units of the currency, as an integer decimal string with no leading zeros: "2500" is $25.00 and "50" is fifty cents. A string rather than a number so no float rounding is ever applied.

          maxLength: 19, pattern: ^(0|[1-9]\d*)$

        - `currency: BetaCurrency`

          Uppercase ISO-4217 currency code. `USD` is the only currency currently supported; the accepted set is closed and grows only when a new currency is priced.

    - `metadata: optional map[string]`

      The session's full metadata after the update, when this field has entries. If the field is absent or `{}`, the metadata did not change or was cleared. To get the metadata, read the session.

    - `title: optional string`

      The session's new title. Present only when the update changed it.

  - `BetaManagedAgentsSessionDeletedEvent object`

    Emitted when a session has been deleted. Terminates any active event stream — no further events will be emitted for this session.

    - `type: "session.deleted"`

    - `id: string`

      Unique identifier for this event.

    - `processed_at: string`

      Timestamp when the session was deleted.

      format: date-time

  - `BetaManagedAgentsSessionUsageEvent object`

    Periodic snapshot of the session's cumulative usage and tracked list cost.

    - `type: "session.usage"`

    - `id: string`

      Unique identifier for this event.

    - `processed_at: string`

      Timestamp when the snapshot was taken.

      format: date-time

    - `usage: BetaManagedAgentsSessionUsageSnapshot`

      The session's cumulative usage at the snapshot time.

      - `active_seconds: optional number`

        Cumulative time in seconds during which the session had at least one thread in running status. Overlapping activity from concurrent threads is counted once. This is the duration the session's runtime cost is priced on.

        format: double

      - `cache_creation: optional BetaManagedAgentsCacheCreationUsage`

        Tokens used to create prompt cache entries, broken down by cache TTL.

        - `ephemeral_1h_input_tokens: optional number`

          Tokens used to create 1-hour ephemeral cache entries.

          format: int64

        - `ephemeral_5m_input_tokens: optional number`

          Tokens used to create 5-minute ephemeral cache entries.

          format: int64

      - `cache_read_input_tokens: optional number`

        Total tokens read from prompt cache.

        format: int64

      - `input_tokens: optional number`

        Total input tokens consumed across all turns.

        format: int64

      - `list_cost: optional BetaMonetaryAmount`

        Cumulative list cost of the session across all turns, priced at public list rates.

      - `output_tokens: optional number`

        Total output tokens generated across all turns.

        format: int64

      - `server_tool_use: optional BetaManagedAgentsServerToolUsage`

        Cumulative server-executed tool usage across all turns.

        - `web_fetch_requests: optional number`

          Number of server-executed web fetch requests.

          format: int32

        - `web_search_requests: optional number`

          Number of server-executed web search requests.

          format: int32

    - `budget: optional BetaManagedAgentsBudgetLimit or null`

      The session's configured budget at the snapshot time, or null when the session has no budget.

  - `BetaManagedAgentsBedrockAgentMCPElicitationEvent object`

    An MCP server needs a person to act before it can finish a tool call, for example to sign in or give consent at a link. MCP calls this an elicitation. The person is the one who signed in through an identity provider and created the session: the `person_actor` in the session's `created_by`. The service sends this event only on a session that a person created and whose agent names a gateway that takes the person's token. On any other session, for example one whose `created_by` is a `role_actor`, a tool call whose MCP server asks ends with an error result.

    Show the request to the person, then send a `user.mcp_elicitation_response` event. Until then, or until a `user.interrupt` reaches the thread, the call waits. Such an interrupt ends the tool call with an error result, and the service applies no answer after it. The wait has no default answer and no time limit, but you can answer only while the session accepts events: a terminated or archived session accepts none. If the person needs a new link, send `accept`. A new link comes only if the MCP server asks again.

    Act on this event when it arrives. Do not wait for `session.status_idle`, which comes only when every thread is idle. The `session.thread_status_idle` event of the waiting thread has `stop_reason.type` `requires_action`, and its `stop_reason.event_ids` holds this event's id.

    - `type: "agent.mcp_elicitation"`

    - `id: string`

      Identifier for this event. A child thread's event has two copies, one in each stream, with the same id. A `user.mcp_elicitation_response` names it in `mcp_elicitation_id`.

      pattern: ^sevt_(local_)?01[1-9A-HJ-NP-Za-km-z]{22}$

    - `mcp_server_name: string`

      Name of the MCP server that asks. It is the same name as on the `agent.mcp_tool_use` event of the waiting call, and it names an entry of `mcp_servers` on the agent whose thread made the call.

    - `mcp_tool_use_id: string`

      The id of the `agent.mcp_tool_use` event of the waiting call. That event has the tool's name. If a child thread made the call, that event may be in the child thread's stream and not in the primary thread's stream. On the primary thread's copy of this event, `session_thread_id` names that thread.

      pattern: ^sevt_(local_)?01[1-9A-HJ-NP-Za-km-z]{22}$

    - `processed_at: string`

      Timestamp when this event was processed.

      format: date-time

    - `request: BetaManagedAgentsBedrockMCPElicitationRequest`

      What the MCP server asks the person to do.

      - `BetaManagedAgentsBedrockMCPElicitationURLRequest object`

        A link that the MCP server asks the person to open. The MCP server writes both the link and the message, and the service checks the form of the link and its host, not the page that it leads to. Every AWS account shares that host, so the host does not show who made the link or where it leads. Treat the link and the message as untrusted content from the MCP server. Show the person the whole link and which MCP server asks (`mcp_server_name` on the `agent.mcp_elicitation` event). Do not fetch or open the link until the person chooses to. Open it in a browser view that neither your application nor a model can read.

        - `type: "url"`

        - `message: string`

          Plain text from the MCP server, at most 10,000 characters. Empty when the MCP server gave none. The service takes the link out of this text: a word that holds the link's host reads `[link removed]`, and the whole text reads `[link removed]` when another word holds a part of the link that can be secret. Show it as plain text. Do not turn any address in it into a clickable link.

        - `url: string or null`

          The link, an `https` address of at most 8,192 bytes on the host `bedrock-agentcore.{region}.amazonaws.com`, where `{region}` is the AWS Region in the gateway's `gateway_arn`, with no port, user name or password. Only the person who created the session can read it. Every other caller gets null: to get the link, your application must read this event while signed in as that person.

    - `session_thread_id: string or null`

      The id of the child thread that made the call. It has a value only on the copy of this event in the primary thread's stream. Null on the child thread's own stream, and when the primary thread made the call. Both copies have the same `id`, so answer once.

      pattern: ^sthr_(local_)?01[1-9A-HJ-NP-Za-km-z]{22}$

  - `BetaManagedAgentsBedrockUserMCPElicitationResponseEvent object`

    An answer to an `agent.mcp_elicitation`, as the service returns it. The event list holds only the answer that the service applied. The response to your send-events request holds this event for every answer, even for an answer that the service did not apply.

    - `type: "user.mcp_elicitation_response"`

    - `id: string`

      Unique identifier for this event.

      pattern: ^sevt_(local_)?01[1-9A-HJ-NP-Za-km-z]{22}$

    - `mcp_elicitation_id: string`

      The id of the `agent.mcp_elicitation` event that this answers.

      pattern: ^sevt_(local_)?01[1-9A-HJ-NP-Za-km-z]{22}$

    - `processed_at: string or null`

      Timestamp when the service applied the answer. Null until then, so it is always null in the response to your send-events request.

      format: date-time

    - `response: BetaManagedAgentsBedrockMCPElicitationResponse`

      The answer. More types can be added: if you read a type that you do not recognize, treat the elicitation as answered.

      - `BetaManagedAgentsBedrockMCPElicitationAccept object`

        Send this in any of three cases: your application has completed the consent (see the parameters of `user.mcp_elicitation_response`), the person has already given the same consent at a different link, or the person needs a new link. The service then makes the tool call again with the same input, and writes no second `agent.mcp_tool_use` event. If the tool is by then removed or disabled, or the `mcp_servers` entry of that name has changed, the service does not make the call, and the tool call ends with an error result. If the first call already changed something, that change can happen twice. `accept` does not show that the consent succeeded: only the MCP server knows that, and it can ask again with a new `agent.mcp_elicitation`.

        - `type: "accept"`

      - `BetaManagedAgentsBedrockMCPElicitationDecline object`

        The person said no. The tool call ends with an error result.

        - `type: "decline"`

      - `BetaManagedAgentsBedrockMCPElicitationCancel object`

        The person left without choosing. The tool call ends with an error result.

        - `type: "cancel"`

    - `sent_by: BetaManagedAgentsCallerIdentity or null`

      The caller that sent this event. Null when no sender was recorded.

    - `session_thread_id: string or null`

      The id of the child thread that waited. Null if the primary thread made the call. It can also be null in the response to your send-events request, for an answer that the service did not apply. This event is in the primary thread's stream.

      pattern: ^sthr_(local_)?01[1-9A-HJ-NP-Za-km-z]{22}$

  - `BetaManagedAgentsSpanModelRequestStartEvent object`

    Emitted when a model request is initiated by the agent.

    - `type: "span.model_request_start"`

    - `id: string`

      Unique identifier for this event.

    - `processed_at: string`

      Timestamp when the model request started.

      format: date-time

  - `BetaManagedAgentsSpanModelRequestEndEvent object`

    Emitted when a model request completes.

    - `type: "span.model_request_end"`

    - `id: string`

      Unique identifier for this event.

    - `is_error: boolean or null`

      Whether the model request resulted in an error.

    - `model_request_start_id: string`

      The id of the corresponding `span.model_request_start` event.

    - `model_usage: BetaManagedAgentsSpanModelUsage`

      Token usage for this model request.

      - `cache_creation_input_tokens: number`

        Tokens used to create prompt cache in this request.

        format: int32

      - `cache_read_input_tokens: number`

        Tokens read from prompt cache in this request.

        format: int32

      - `input_tokens: number`

        Input tokens consumed by this request.

        format: int32

      - `output_tokens: number`

        Output tokens generated by this request.

        format: int32

      - `speed: optional "standard" or "fast" or null`

        Inference speed tier this request actually ran at. Mirrors `usage.speed` on /v1/messages. Only present when the fast-mode beta is active.

        - `"standard"`

        - `"fast"`

    - `processed_at: string`

      Timestamp when the model request completed.

      format: date-time

  - `BetaManagedAgentsSpanOutcomeEvaluationStartEvent object`

    Emitted when an outcome evaluation cycle begins.

    - `type: "span.outcome_evaluation_start"`

    - `id: string`

      Unique identifier for this event.

    - `iteration: number`

      0-indexed revision cycle. 0 is the first evaluation; 1 is the re-evaluation after the first revision; etc.

      format: int32

    - `outcome_id: string`

      The `outc_` ID of the outcome being evaluated.

    - `processed_at: string`

      Timestamp when outcome evaluation started.

      format: date-time

  - `BetaManagedAgentsSpanOutcomeEvaluationOngoingEvent object`

    Periodic heartbeat emitted while an outcome evaluation cycle is in progress. Distinguishes 'evaluation is actively running' from 'evaluation is stuck' between the corresponding `span.outcome_evaluation_start` and `span.outcome_evaluation_end` events.

    - `type: "span.outcome_evaluation_ongoing"`

    - `id: string`

      Unique identifier for this event.

    - `iteration: number`

      0-indexed revision cycle, matching the corresponding `span.outcome_evaluation_start`.

      format: int32

    - `outcome_id: string`

      The `outc_` ID of the outcome being evaluated.

    - `processed_at: string`

      Timestamp when this heartbeat was emitted.

      format: date-time

  - `BetaManagedAgentsSpanOutcomeEvaluationEndEvent object`

    Emitted when an outcome evaluation cycle completes. Carries the verdict and aggregate token usage. A verdict of `needs_revision` means another evaluation cycle follows; `satisfied`, `max_iterations_reached`, `failed`, or `interrupted` are terminal — no further evaluation cycles follow.

    - `type: "span.outcome_evaluation_end"`

    - `id: string`

      Unique identifier for this event.

    - `explanation: string`

      Human-readable explanation of the verdict. For `needs_revision`, describes which criteria failed and why.

    - `iteration: number`

      0-indexed revision cycle, matching the corresponding `span.outcome_evaluation_start`.

      format: int32

    - `outcome_evaluation_start_id: string`

      The id of the corresponding `span.outcome_evaluation_start` event.

    - `outcome_id: string`

      The `outc_` ID of the outcome being evaluated.

    - `processed_at: string`

      Timestamp when outcome evaluation ended.

      format: date-time

    - `result: string`

      Evaluation verdict. 'satisfied': criteria met, session goes idle. 'needs_revision': criteria not met, another revision cycle follows. 'max_iterations_reached': evaluation budget exhausted with criteria still unmet — one final acknowledgment turn follows before the session goes idle, but no further evaluation runs. 'failed': grader determined the rubric does not apply to the deliverables. 'interrupted': user sent an interrupt while evaluation was in progress.

    - `usage: BetaManagedAgentsSpanModelUsage`

      Aggregate token usage for this evaluation cycle. Sums across all grader model requests within the cycle.

  - `BetaManagedAgentsStartEvent object`

    Opens a preview of a buffered event. Carries the previewed event's type and id only. Followed by zero or more event_delta events with the same event id, normally concluded by the buffered event carrying that id. If the producing model request ends without that event (an error or interrupt mid-stream), its terminal span.model_request_end closes the preview. Only sent on stream connections that opt in via event_deltas; never appears in event history.

    - `type: "event_start"`

    - `event: BetaManagedAgentsStartEventPreview`

      The previewed event's type and id. The event type determines which delta types the preview's event_delta events carry: agent.message events stream content_delta fragments; agent.thinking previews are start-only — no deltas follow, and the buffered agent.thinking with the same id concludes them.

      - `BetaManagedAgentsAgentMessagePreview object`

        - `type: "agent.message"`

        - `id: string`

          The id the buffered agent.message will carry if it is emitted. Matches the event_id on this preview's event_delta events.

      - `BetaManagedAgentsAgentThinkingPreview object`

        - `type: "agent.thinking"`

        - `id: string`

          The id the buffered agent.thinking will carry if it is emitted. Start-only — no event_delta events follow.

  - `BetaManagedAgentsDeltaEvent object`

    An incremental update to an event that is still being streamed. Deltas are best-effort and may stop early; when the buffered event with id == event_id is produced it carries the complete content. A model request that ends early (an error or interrupt) produces no buffered event — its terminal span.model_request_end closes the preview. Only sent on stream connections that opt in via event_deltas; never appears in event history.

    - `type: "event_delta"`

    - `delta: BetaManagedAgentsDeltaContent`

      One fragment of the previewed event. The delta type is named for the previewed event's field it streams into: agent.message events stream content_delta fragments, each a partial element of the content array.

      - `type: "content_delta"`

      - `content: BetaManagedAgentsTextBlock`

        A partial element of the content array at index, typed like the element itself — the same shape the buffered agent.message carries in content.

      - `index: optional number`

        Which entry in the previewed event's content array this fragment lands in. Insert content as that entry when the index is new; append to the existing entry otherwise.

    - `event_id: string`

      The id of the event being previewed. Matches event.id on the corresponding event_start and the buffered event that reconciles the preview.

### Example

```bash
curl https://bedrock.$AWS_REGION.amazonaws.com/anthropic/v1/sessions/$SESSION_ID/threads/$THREAD_ID/stream \
    -H 'anthropic-version: 2026-10-21' \
    -H 'anthropic-beta: managed-agents-2026-04-01' \
    --aws-sigv4 "aws:amz:$AWS_REGION:bedrock" \
    --user "$AWS_ACCESS_KEY_ID:$AWS_SECRET_ACCESS_KEY" \
    -H "x-amz-security-token: $AWS_SESSION_TOKEN"
```

#### Response (200)

```json
{
  "id": "sevt_011CZkZGPp1iBcp4kaQSihUm",
  "content": [
    {
      "text": "Summarize claim 2291.",
      "type": "text"
    }
  ],
  "sent_by": {
    "arn": "arn:aws:iam::111122223333:role/ExampleRole",
    "role_id": "AROAEXAMPLEID",
    "type": "role_actor"
  },
  "type": "user.message",
  "processed_at": "2026-03-15T10:00:00Z"
}
```