---
title: Events
url: https://platform.claude.com/docs/en/api/beta/sessions/events
---

# Events

See the [Amazon Bedrock version](/docs/en/api/http/beta/bedrock/sessions/events.md) of this page.

## List Events

**GET** `/v1/sessions/{session_id}/events`

List Events

### Path parameters

- `session_id: string`

### Query parameters

- `"created_at[gt]": optional string`

  Return events created after this time (exclusive). Compared against the event's `processed_at` value.

  format: date-time

- `"created_at[gte]": optional string`

  Return events created at or after this time (inclusive). Compared against the event's `processed_at` value.

  format: date-time

- `"created_at[lt]": optional string`

  Return events created before this time (exclusive). Compared against the event's `processed_at` value.

  format: date-time

- `"created_at[lte]": optional string`

  Return events created at or before this time (inclusive). Compared against the event's `processed_at` value.

  format: date-time

- `limit: optional number`

  format: int32, maximum: 1000

- `order: optional "asc" or "desc"`

  Sort direction for results, ordered by the event's `processed_at`. Defaults to `asc` (chronological).

  - `"asc"`

  - `"desc"`

- `page: optional string`

  Opaque pagination cursor from a previous response's `next_page`.

- `"types[]": optional array of BetaManagedAgentsSessionEventType`

  Filter by event type. Values match the `type` field on returned events (for example, `user.message` or `agent.tool_use`). Omit to return all event types.

  - `"user.message"`

  - `"user.interrupt"`

  - `"user.tool_confirmation"`

  - `"user.custom_tool_result"`

  - `"agent.custom_tool_use"`

  - `"agent.message"`

  - `"agent.thinking"`

  - `"agent.mcp_tool_use"`

  - `"agent.mcp_tool_result"`

  - `"agent.tool_use"`

  - `"agent.tool_result"`

  - `"agent.thread_message_received"`

  - `"agent.thread_message_sent"`

  - `"agent.thread_context_compacted"`

  - `"session.error"`

  - `"session.status_rescheduled"`

  - `"session.status_running"`

  - `"session.status_idle"`

  - `"session.status_terminated"`

  - `"session.thread_created"`

  - `"span.outcome_evaluation_start"`

  - `"span.outcome_evaluation_end"`

  - `"span.model_request_start"`

  - `"span.model_request_end"`

  - `"span.outcome_evaluation_ongoing"`

  - `"user.define_outcome"`

  - `"session.thread_status_running"`

  - `"session.thread_status_idle"`

  - `"session.thread_status_terminated"`

  - `"user.tool_result"`

  - `"session.thread_status_rescheduled"`

  - `"session.updated"`

  - `"system.message"`

  - `"session.usage"`

  - `"workflow_run.created"`

  - `"workflow_run.status_running"`

  - `"workflow_run.status_idle"`

  - `"workflow_run.status_ended"`

  - `"workflow_run.error"`

  - `"workflow_run.phase_started"`

  - `"workflow_run.phase_ended"`

### Headers

- `"anthropic-version": optional string`

  The version of the Claude API you want to use.

  Read more about versioning and our version history [here](https://platform.claude.com/docs/en/api/versioning?sdk=http).

- `"anthropic-beta": optional array of AnthropicBeta`

  This endpoint is in beta: requests must send `managed-agents-2026-04-01` in this header.

  - `string`

  - `"computer-use-2024-10-22"`

  - `"computer-use-2025-01-24"`

  - `"output-128k-2025-02-19"`

  - `"mcp-client-2025-04-04"`

  - `"mcp-client-2025-11-20"`

  - `"dev-full-thinking-2025-05-14"`

  - `"interleaved-thinking-2025-05-14"`

  - `"code-execution-2025-05-22"`

  - `"context-1m-2025-08-07"`

  - `"context-management-2025-06-27"`

  - `"model-context-window-exceeded-2025-08-26"`

  - `"fast-mode-2026-02-01"`

  - `"output-300k-2026-03-24"`

  - `"user-profiles-2026-03-24"`

  - `"user-profiles-2026-08-18"`

  - `"user-profiles-2026-09-04"`

  - `"advisor-tool-2026-03-01"`

  - `"managed-agents-2026-04-01"`

  - `"dreaming-2026-04-21"`

  - `"thinking-token-count-2026-05-13"`

  - `"server-side-fallback-2026-06-01"`

  - `"server-side-fallback-2026-07-01"`

  - `"fallback-credit-2026-06-01"`

  - `"fallback-credit-2026-07-01"`

  - `"agent-memory-2026-07-22"`

  - `"mid-conversation-tool-changes-2026-07-01"`

  - `"compact-2026-01-12"`

  - `"computer-use-2025-11-24"`

  - `"mcp-tunnels-2026-06-22"`

  - `"structured-outputs-2025-11-13"`

  - `"task-budgets-2026-03-13"`

  - `"thinking-display-updates-2026-08-18"`

  - `"mid-conversation-output-config-2026-07-01"`

  - `"thinking-binding-controls-2026-08-01"`

  - `"mid-conversation-system-clear-at-2026-08-21"`

  - `"compact-2026-09-04"`

  - `"inline-tools-2026-09-15"`

  - `"mcp-client-2026-09-15"`

  - `"ce-plugins-2026-09-01"`

  - `"spend-limit-reads-2026-09-26"`

  - `"telemetry-destinations-2026-08-11"`

  - `"webhooks-2026-10-07"`

  - `"admin-user-sign-out-2026-10-08"`

  - `"message-threads-2026-08-12"`

  - `"analytics-usage-cost-2026-08-24"`

  - `"experimental-claude-tag-2026-10-21"`

  - `"admin-ip-allowlist-2026-10-22"`

  - `"ce-claude-code-managed-settings-2026-10-06"`

  - `"ce-connectors-2026-09-16"`

  - `"ce-project-tags-2026-10-09"`

  - `"efs-2026-10-01"`

  - `"google-managed-data-controls-2026-09-01"`

  - `"mcp-client-2026-11-21"`

  - `"platform-efs-attestation-2026-11-05"`

  - `"resumption-2026-10-08"`

  - `"thinking-display-titles-2026-12-01"`

  - `"user-profiles-billing-2026-10-01"`

- `"anthropic-workspace-id": optional string`

  Optional header to select the Workspace for this request. The value is a Workspace ID (for example, `wrkspc_011CZkZaBF1tNoB5wlCeusgy`).

  Only needed for credentials that can act on more than one Workspace. A credential that belongs to a specific Workspace may omit it; if sent, it must match that Workspace.

### Returns

- `data: optional array of BetaManagedAgentsSessionEvent`

  Events for the session, ordered by `processed_at`.

  - `BetaManagedAgentsUserMessageEvent object`

    A user message event in the session conversation.

    - `type: "user.message"`

    - `id: string`

      Unique identifier for this event.

    - `content: array of BetaManagedAgentsTextBlock or BetaManagedAgentsImageBlock or BetaManagedAgentsDocumentBlock or BetaManagedAgentsRedactedBlock`

      Array of content blocks comprising the user message.

      - `BetaManagedAgentsTextBlock object`

        Regular text content.

        - `type: "text"`

        - `text: string`

          The text content.

          minLength: 1

      - `BetaManagedAgentsImageBlock object`

        Image content specified directly as base64 data or as a reference via a URL.

        - `type: "image"`

        - `source: BetaManagedAgentsBase64ImageSource or BetaManagedAgentsURLImageSource or BetaManagedAgentsFileImageSource`

          The source of the image data.

          - `BetaManagedAgentsBase64ImageSource object`

            Base64-encoded image data.

            - `type: "base64"`

            - `data: string`

              Base64-encoded image data.

              minLength: 1

            - `media_type: string`

              MIME type of the image (e.g., "image/png", "image/jpeg", "image/gif", "image/webp").

              minLength: 1

          - `BetaManagedAgentsURLImageSource object`

            Image referenced by URL.

            - `type: "url"`

            - `url: string`

              URL of the image to fetch.

              minLength: 1

          - `BetaManagedAgentsFileImageSource object`

            Image referenced by file ID.

            - `type: "file"`

            - `file_id: string`

              ID of a previously uploaded file.

              minLength: 1

      - `BetaManagedAgentsDocumentBlock object`

        Document content, either specified directly as base64 data, as text, or as a reference via a URL.

        - `type: "document"`

        - `source: BetaManagedAgentsBase64DocumentSource or BetaManagedAgentsPlainTextDocumentSource or BetaManagedAgentsURLDocumentSource or BetaManagedAgentsFileDocumentSource`

          The source of the document data.

          - `BetaManagedAgentsBase64DocumentSource object`

            Base64-encoded document data.

            - `type: "base64"`

            - `data: string`

              Base64-encoded document data.

              minLength: 1

            - `media_type: string`

              MIME type of the document (e.g., "application/pdf").

              minLength: 1

          - `BetaManagedAgentsPlainTextDocumentSource object`

            Plain text document content.

            - `type: "text"`

            - `data: string`

              The plain text content.

              minLength: 1

            - `media_type: "text/plain"`

              MIME type of the text content. Must be "text/plain".

          - `BetaManagedAgentsURLDocumentSource object`

            Document referenced by URL.

            - `type: "url"`

            - `url: string`

              URL of the document to fetch.

              minLength: 1

          - `BetaManagedAgentsFileDocumentSource object`

            Document referenced by file ID.

            - `type: "file"`

            - `file_id: string`

              ID of a previously uploaded file.

              minLength: 1

        - `context: optional string or null`

          Additional context about the document for the model.

        - `title: optional string or null`

          The title of the document.

      - `BetaManagedAgentsRedactedBlock object`

        Placeholder for content withheld by Anthropic model policy.

        - `type: "redacted"`

    - `processed_at: optional string or null`

      Timestamp when the agent finished processing this message.

      format: date-time

  - `BetaManagedAgentsUserInterruptEvent object`

    An interrupt event that pauses agent execution and returns control to the user.

    - `type: "user.interrupt"`

    - `id: string`

      Unique identifier for this event.

    - `processed_at: optional string or null`

      Timestamp when the interrupt was processed.

      format: date-time

    - `session_thread_id: optional string or null`

      If absent, interrupts every non-archived thread in a multiagent session (or the primary alone in a single-agent session). If present, interrupts only the named thread.

  - `BetaManagedAgentsUserToolConfirmationEvent object`

    A tool confirmation event that approves or denies a pending tool execution.

    - `type: "user.tool_confirmation"`

    - `id: string`

      Unique identifier for this event.

    - `result: "allow" or "deny"`

      The confirmation result: 'allow' or 'deny'.

      - `"allow"`

      - `"deny"`

    - `tool_use_id: string`

      The id of the `agent.tool_use`, `agent.mcp_tool_use` or `agent.custom_tool_use` event this confirmation answers. That event has `evaluated_permission` `ask`. A `session.status_idle` [event's](https://platform.claude.com/docs/en/api/beta/sessions/events/list?sdk=http#beta_managed_agents_session_requires_action.event_ids) `stop_reason.event_ids` field can also list the id, but that event can come much later, or never.

    - `deny_message: optional string or null`

      Optional message providing context for a 'deny' decision. Only allowed when result is 'deny'.

      maxLength: 10000

    - `processed_at: optional string or null`

      Timestamp when the confirmation was processed.

      format: date-time

    - `session_thread_id: optional string or null`

      Set by the server to the subagent thread this confirmation was routed to. Omitted when it was routed to the primary thread.

  - `BetaManagedAgentsUserCustomToolResultEvent object`

    Event sent by the client providing the result of a custom tool execution.

    - `type: "user.custom_tool_result"`

    - `id: string`

      Unique identifier for this event.

    - `custom_tool_use_id: string`

      The id of the `agent.custom_tool_use` event this result corresponds to. A `session.status_idle` [event's](https://platform.claude.com/docs/en/api/beta/sessions/events/list?sdk=http#beta_managed_agents_session_requires_action.event_ids) `stop_reason.event_ids` field can also list the id, but that event can come much later, or never.

    - `content: optional array of BetaManagedAgentsTextBlock or BetaManagedAgentsImageBlock or BetaManagedAgentsDocumentBlock or BetaManagedAgentsSearchResultBlock`

      The result content returned by the tool.

      - `BetaManagedAgentsTextBlock object`

        Regular text content.

      - `BetaManagedAgentsImageBlock object`

        Image content specified directly as base64 data or as a reference via a URL.

      - `BetaManagedAgentsDocumentBlock object`

        Document content, either specified directly as base64 data, as text, or as a reference via a URL.

      - `BetaManagedAgentsSearchResultBlock object`

        A block containing a web search result.

        - `type: "search_result"`

        - `citations: BetaManagedAgentsSearchResultCitations`

          Citation settings for this search result.

          - `enabled: boolean`

            Whether citations are enabled for this search result.

        - `content: array of BetaManagedAgentsSearchResultContent`

          Array of text content blocks from the search result.

          - `type: "text"`

          - `text: string`

            The text content.

            minLength: 1

        - `source: string`

          The URL source of the search result.

          minLength: 1

        - `title: string`

          The title of the search result.

          minLength: 1

    - `is_error: optional boolean or null`

      Whether the tool execution resulted in an error.

    - `processed_at: optional string or null`

      Timestamp when this result was processed.

      format: date-time

    - `session_thread_id: optional string or null`

      Set by the server to the subagent thread this result was routed to. Omitted when it was routed to the primary thread.

  - `BetaManagedAgentsAgentCustomToolUseEvent object`

    Event emitted when the agent calls a custom tool. When `evaluated_permission` is present, act on it as soon as this event arrives, without waiting for `session.status_idle`: on `allow`, run the tool and send `user.custom_tool_result`; on `ask`, send `user.tool_confirmation`; on `deny`, do not run the tool. The session stays `running` while it has other work to do, so an idle event for this call can come much later, or never. When `evaluated_permission` is absent, no decision is shown and the server may have refused the call: run it only once a `session.status_idle` lists its id in `stop_reason.event_ids`, even if that takes a long time or never happens. In either case, the server can close a call before the client answers it, for example at an interrupt: a result for this event's id that the client did not send then appears on the thread that made the call. The call is then over: do not start the tool, stop it if it is running, and send nothing more for this id.

    - `type: "agent.custom_tool_use"`

    - `id: string`

      Unique identifier for this event.

    - `input: map[unknown]`

      Input parameters for the tool call.

    - `name: string`

      Name of the custom tool being called.

    - `processed_at: string`

      Timestamp when this tool use was processed.

      format: date-time

    - `evaluated_permission: optional BetaManagedAgentsAgentEvaluatedPermission`

      The server's permission decision for this call. allow: the call waits for the client to run the tool and send `user.custom_tool_result`. ask: the call waits for a `user.tool_confirmation` naming this event's id; if the client allows the call, it then runs the tool and sends `user.custom_tool_result` for the same id, and no new `agent.custom_tool_use` event comes for it. deny: the call is not for the client to run; the server closes it with an error result itself, and any result the client sends for this id has no effect. Can be absent, for example on events recorded before custom tools carried a permission policy. An absent value is not a decision, and the server may have refused the call: run such a call only once a `session.status_idle` lists its id in `stop_reason.event_ids`. If `evaluated_permission` is present, do not wait for an idle event.

      - `"allow"`

      - `"ask"`

      - `"deny"`

    - `evaluation: optional BetaManagedAgentsAgentToolEvaluation`

      Which resolved permission_policy produced evaluated_permission: always_allow, always_ask, or auto (with the server's per-invocation judgement). Absent when evaluated_permission is absent, and when the server refused the call before any policy applied (for example, the tool was removed from the session); such a refusal has evaluated_permission deny.

      - `BetaManagedAgentsAgentToolEvaluationAlwaysAllow object`

        The resolved permission_policy was always_allow; accompanies evaluated_permission "allow".

        - `type: "always_allow"`

      - `BetaManagedAgentsAgentToolEvaluationAlwaysAsk object`

        The resolved permission_policy was always_ask; accompanies evaluated_permission "ask".

        - `type: "always_ask"`

      - `BetaManagedAgentsAgentToolEvaluationAuto object`

        The resolved permission_policy was auto: the server judged this invocation individually.

        - `type: "auto"`

        - `evaluated_permission: BetaManagedAgentsAgentAutoEvaluatedPermission`

          The server's judgement for this invocation.

          - `BetaManagedAgentsAgentAutoEvaluatedPermissionAllow object`

            The server judged the invocation safe to execute without client approval.

            - `type: "allow"`

          - `BetaManagedAgentsAgentAutoEvaluatedPermissionAsk object`

            The server reached no judgement; the invocation is held for client approval.

            - `type: "ask"`

            - `reason_code: string`

              The judgement's grounds in registry-bound terms, for client branching and audit rather than end-user display. Open registry; currently "indeterminate" (no judgement was reached). Clients must tolerate values outside this set.

              maxLength: 64

          - `BetaManagedAgentsAgentAutoEvaluatedPermissionDeny object`

            The server judged the invocation high-risk, or reached no judgement and did not hold it for client approval (for example, because the organization is out of credits or has reached a spend limit): it is not executed, and an error tool result is appended in its place.

            - `type: "deny"`

            - `reason_code: string`

              The judgement's grounds in registry-bound terms. Open registry; currently "high_risk" (judged high-risk; the call does not run) and "indeterminate" (no judgement was reached; the call does not run). Clients must tolerate values outside this set.

              maxLength: 64

    - `session_thread_id: optional string or null`

      When set, this event was cross-posted from a subagent's thread to surface its custom tool use on the primary thread's stream. Empty on the thread's own events. Informational only: the server routes the matching `user.custom_tool_result` by `custom_tool_use_id`, so clients do not send it back.

  - `BetaManagedAgentsAgentMessageEvent object`

    An agent response event in the session conversation.

    - `type: "agent.message"`

    - `id: string`

      Unique identifier for this event.

    - `content: array of BetaManagedAgentsTextBlock or BetaManagedAgentsRedactedBlock`

      Array of text blocks comprising the agent response.

      - `BetaManagedAgentsTextBlock object`

        Regular text content.

      - `BetaManagedAgentsRedactedBlock object`

        Placeholder for content withheld by Anthropic model policy.

    - `processed_at: string`

      Timestamp when this response was generated.

      format: date-time

  - `BetaManagedAgentsAgentThinkingEvent object`

    Indicates the agent is making forward progress via extended thinking. A progress signal, not a content carrier.

    - `type: "agent.thinking"`

    - `id: string`

      Unique identifier for this event.

    - `processed_at: string`

      Timestamp when this thinking was produced.

      format: date-time

  - `BetaManagedAgentsAgentMCPToolUseEvent object`

    Event emitted when the agent invokes a tool provided by an MCP server.

    - `type: "agent.mcp_tool_use"`

    - `id: string`

      Unique identifier for this event.

    - `input: map[unknown]`

      Input parameters for the tool call.

    - `mcp_server_name: string`

      Name of the MCP server providing the tool.

    - `name: string`

      Name of the MCP tool being used.

    - `processed_at: string`

      Timestamp when this event was processed.

      format: date-time

    - `evaluated_permission: optional BetaManagedAgentsAgentEvaluatedPermission`

      The evaluated permission policy for this tool invocation.

    - `evaluation: optional BetaManagedAgentsAgentToolEvaluation`

      Which resolved permission_policy produced evaluated_permission: always_allow, always_ask, or auto (with the server's per-invocation judgement). Absent only when the server refused the call before any policy applied (for example, the named tool is not enabled in the session); such a refusal has evaluated_permission deny. An event recorded before this field existed reads as the arm its evaluated_permission implies (always_allow for allow, always_ask for ask).

    - `session_thread_id: optional string or null`

      When set, this event was cross-posted from a subagent's thread to surface its permission request on the primary thread's stream. Empty on the thread's own events. Informational only: the server routes the matching `user.tool_confirmation` by `tool_use_id`, so clients do not send it back.

  - `BetaManagedAgentsAgentMCPToolResultEvent object`

    Event representing the result of an MCP tool execution.

    - `type: "agent.mcp_tool_result"`

    - `id: string`

      Unique identifier for this event.

    - `mcp_tool_use_id: string`

      The id of the `agent.mcp_tool_use` event this result corresponds to.

    - `processed_at: string`

      Timestamp when this event was processed.

      format: date-time

    - `content: optional array of BetaManagedAgentsTextBlock or BetaManagedAgentsImageBlock or BetaManagedAgentsDocumentBlock or BetaManagedAgentsSearchResultBlock`

      The result content returned by the tool.

      - `BetaManagedAgentsTextBlock object`

        Regular text content.

      - `BetaManagedAgentsImageBlock object`

        Image content specified directly as base64 data or as a reference via a URL.

      - `BetaManagedAgentsDocumentBlock object`

        Document content, either specified directly as base64 data, as text, or as a reference via a URL.

      - `BetaManagedAgentsSearchResultBlock object`

        A block containing a web search result.

    - `is_error: optional boolean or null`

      Whether the tool execution resulted in an error.

  - `BetaManagedAgentsAgentToolUseEvent object`

    Event emitted when the agent invokes a built-in agent tool.

    - `type: "agent.tool_use"`

    - `id: string`

      Unique identifier for this event.

    - `input: map[unknown]`

      Input parameters for the tool call.

    - `name: string`

      Name of the agent tool being used.

    - `processed_at: string`

      Timestamp when this event was processed.

      format: date-time

    - `evaluated_permission: optional BetaManagedAgentsAgentEvaluatedPermission`

      The evaluated permission policy for this tool invocation.

    - `evaluation: optional BetaManagedAgentsAgentToolEvaluation`

      Which resolved permission_policy produced evaluated_permission: always_allow, always_ask, or auto (with the server's per-invocation judgement). Absent only when the server refused the call before any policy applied (for example, the named tool is not enabled in the session); such a refusal has evaluated_permission deny. An event recorded before this field existed reads as the arm its evaluated_permission implies (always_allow for allow, always_ask for ask).

    - `session_thread_id: optional string or null`

      When set, this event was cross-posted from a subagent's thread to surface its permission request on the primary thread's stream. Empty on the thread's own events. Informational only: the server routes the matching `user.tool_confirmation` or `user.tool_result` by `tool_use_id`, so clients do not send it back.

  - `BetaManagedAgentsAgentToolResultEvent object`

    Event representing the result of an agent tool execution.

    - `type: "agent.tool_result"`

    - `id: string`

      Unique identifier for this event.

    - `processed_at: string`

      Timestamp when this event was processed.

      format: date-time

    - `tool_use_id: string`

      The id of the `agent.tool_use` event this result corresponds to.

    - `content: optional array of BetaManagedAgentsTextBlock or BetaManagedAgentsImageBlock or BetaManagedAgentsDocumentBlock or BetaManagedAgentsSearchResultBlock`

      The result content returned by the tool.

      - `BetaManagedAgentsTextBlock object`

        Regular text content.

      - `BetaManagedAgentsImageBlock object`

        Image content specified directly as base64 data or as a reference via a URL.

      - `BetaManagedAgentsDocumentBlock object`

        Document content, either specified directly as base64 data, as text, or as a reference via a URL.

      - `BetaManagedAgentsSearchResultBlock object`

        A block containing a web search result.

    - `is_error: optional boolean or null`

      Whether the tool execution resulted in an error.

  - `BetaManagedAgentsAgentThreadMessageReceivedEvent object`

    Delivery event written to the target thread's input stream when an agent-to-agent message arrives.

    - `type: "agent.thread_message_received"`

    - `id: string`

      Unique identifier for this event.

    - `content: array of BetaManagedAgentsTextBlock or BetaManagedAgentsImageBlock or BetaManagedAgentsDocumentBlock or BetaManagedAgentsRedactedBlock`

      Message content blocks.

      - `BetaManagedAgentsTextBlock object`

        Regular text content.

      - `BetaManagedAgentsImageBlock object`

        Image content specified directly as base64 data or as a reference via a URL.

      - `BetaManagedAgentsDocumentBlock object`

        Document content, either specified directly as base64 data, as text, or as a reference via a URL.

      - `BetaManagedAgentsRedactedBlock object`

        Placeholder for content withheld by Anthropic model policy.

    - `from_session_thread_id: string`

      Public `sthr_` ID of the thread that sent the message.

    - `processed_at: string`

      Timestamp when the message was received.

      format: date-time

    - `from_agent_name: optional string or null`

      Name of the callable agent this message came from. Absent when received from the primary agent.

  - `BetaManagedAgentsAgentThreadMessageSentEvent object`

    Observability event emitted to the sender's output stream when an agent-to-agent message is sent.

    - `type: "agent.thread_message_sent"`

    - `id: string`

      Unique identifier for this event.

    - `content: array of BetaManagedAgentsTextBlock or BetaManagedAgentsImageBlock or BetaManagedAgentsDocumentBlock or BetaManagedAgentsRedactedBlock`

      Message content blocks.

      - `BetaManagedAgentsTextBlock object`

        Regular text content.

      - `BetaManagedAgentsImageBlock object`

        Image content specified directly as base64 data or as a reference via a URL.

      - `BetaManagedAgentsDocumentBlock object`

        Document content, either specified directly as base64 data, as text, or as a reference via a URL.

      - `BetaManagedAgentsRedactedBlock object`

        Placeholder for content withheld by Anthropic model policy.

    - `processed_at: string`

      Timestamp when the message was sent.

      format: date-time

    - `to_session_thread_id: string`

      Public `sthr_` ID of the thread the message was sent to.

    - `to_agent_name: optional string or null`

      Name of the callable agent this message was sent to. Absent when sent to the primary agent.

  - `BetaManagedAgentsAgentThreadContextCompactedEvent object`

    Indicates that context compaction (summarization) occurred during the session.

    - `type: "agent.thread_context_compacted"`

    - `id: string`

      Unique identifier for this event.

    - `processed_at: string`

      Timestamp when compaction was processed.

      format: date-time

  - `BetaManagedAgentsSessionErrorEvent object`

    An error event indicating a problem occurred during session execution.

    - `type: "session.error"`

    - `id: string`

      Unique identifier for this event.

    - `error: BetaManagedAgentsUnknownErrorObject or BetaManagedAgentsModelOverloadedErrorObject or BetaManagedAgentsModelRateLimitedErrorObject or 17 more`

      - `BetaManagedAgentsUnknownErrorObject object`

        An unknown or unexpected error occurred during session execution. A fallback variant; clients that don't recognize a new error code can match on `retry_status` and `message` alone.

        - `type: "unknown_error"`

        - `message: string`

          Human-readable error description.

        - `retry_status: BetaManagedAgentsRetryStatusRetrying or BetaManagedAgentsRetryStatusExhausted or BetaManagedAgentsRetryStatusTerminal`

          What the client should do next.

          - `BetaManagedAgentsRetryStatusRetrying object`

            The server is retrying automatically. Client should wait; the same error type may fire again as retrying, then once as exhausted when the retry budget runs out.

            - `type: "retrying"`

          - `BetaManagedAgentsRetryStatusExhausted object`

            This turn is dead and the session returns to idle. Client may send a new prompt. User messages that the agent has not yet read stay queued for a later turn. If the session has `async_tools` enabled, it can stay `running` with no time limit. The client can send a new prompt before it goes idle, which can end open tool calls. It can also go idle with `requires_action` if a tool call still waits on the client.

            - `type: "exhausted"`

          - `BetaManagedAgentsRetryStatusTerminal object`

            The session encountered a terminal error and will transition to `terminated` state.

            - `type: "terminal"`

      - `BetaManagedAgentsModelOverloadedErrorObject object`

        The model is currently overloaded. Emitted after automatic retries are exhausted.

        - `type: "model_overloaded_error"`

        - `message: string`

          Human-readable error description.

        - `retry_status: BetaManagedAgentsRetryStatusRetrying or BetaManagedAgentsRetryStatusExhausted or BetaManagedAgentsRetryStatusTerminal`

          What the client should do next.

          - `BetaManagedAgentsRetryStatusRetrying object`

            The server is retrying automatically. Client should wait; the same error type may fire again as retrying, then once as exhausted when the retry budget runs out.

          - `BetaManagedAgentsRetryStatusExhausted object`

            This turn is dead and the session returns to idle. Client may send a new prompt. User messages that the agent has not yet read stay queued for a later turn. If the session has `async_tools` enabled, it can stay `running` with no time limit. The client can send a new prompt before it goes idle, which can end open tool calls. It can also go idle with `requires_action` if a tool call still waits on the client.

          - `BetaManagedAgentsRetryStatusTerminal object`

            The session encountered a terminal error and will transition to `terminated` state.

      - `BetaManagedAgentsModelRateLimitedErrorObject object`

        The model request was rate-limited.

        - `type: "model_rate_limited_error"`

        - `message: string`

          Human-readable error description.

        - `retry_status: BetaManagedAgentsRetryStatusRetrying or BetaManagedAgentsRetryStatusExhausted or BetaManagedAgentsRetryStatusTerminal`

          What the client should do next.

          - `BetaManagedAgentsRetryStatusRetrying object`

            The server is retrying automatically. Client should wait; the same error type may fire again as retrying, then once as exhausted when the retry budget runs out.

          - `BetaManagedAgentsRetryStatusExhausted object`

            This turn is dead and the session returns to idle. Client may send a new prompt. User messages that the agent has not yet read stay queued for a later turn. If the session has `async_tools` enabled, it can stay `running` with no time limit. The client can send a new prompt before it goes idle, which can end open tool calls. It can also go idle with `requires_action` if a tool call still waits on the client.

          - `BetaManagedAgentsRetryStatusTerminal object`

            The session encountered a terminal error and will transition to `terminated` state.

      - `BetaManagedAgentsModelRequestFailedErrorObject object`

        A model request failed for a reason other than overload or rate-limiting.

        - `type: "model_request_failed_error"`

        - `message: string`

          Human-readable error description.

        - `retry_status: BetaManagedAgentsRetryStatusRetrying or BetaManagedAgentsRetryStatusExhausted or BetaManagedAgentsRetryStatusTerminal`

          What the client should do next.

          - `BetaManagedAgentsRetryStatusRetrying object`

            The server is retrying automatically. Client should wait; the same error type may fire again as retrying, then once as exhausted when the retry budget runs out.

          - `BetaManagedAgentsRetryStatusExhausted object`

            This turn is dead and the session returns to idle. Client may send a new prompt. User messages that the agent has not yet read stay queued for a later turn. If the session has `async_tools` enabled, it can stay `running` with no time limit. The client can send a new prompt before it goes idle, which can end open tool calls. It can also go idle with `requires_action` if a tool call still waits on the client.

          - `BetaManagedAgentsRetryStatusTerminal object`

            The session encountered a terminal error and will transition to `terminated` state.

      - `BetaManagedAgentsMCPConnectionFailedErrorObject object`

        Failed to connect to an MCP server.

        - `type: "mcp_connection_failed_error"`

        - `mcp_server_name: string`

          Name of the MCP server that failed to connect.

        - `message: string`

          Human-readable error description.

        - `retry_status: BetaManagedAgentsRetryStatusRetrying or BetaManagedAgentsRetryStatusExhausted or BetaManagedAgentsRetryStatusTerminal`

          What the client should do next.

          - `BetaManagedAgentsRetryStatusRetrying object`

            The server is retrying automatically. Client should wait; the same error type may fire again as retrying, then once as exhausted when the retry budget runs out.

          - `BetaManagedAgentsRetryStatusExhausted object`

            This turn is dead and the session returns to idle. Client may send a new prompt. User messages that the agent has not yet read stay queued for a later turn. If the session has `async_tools` enabled, it can stay `running` with no time limit. The client can send a new prompt before it goes idle, which can end open tool calls. It can also go idle with `requires_action` if a tool call still waits on the client.

          - `BetaManagedAgentsRetryStatusTerminal object`

            The session encountered a terminal error and will transition to `terminated` state.

      - `BetaManagedAgentsMCPAuthenticationFailedErrorObject object`

        Authentication to an MCP server failed.

        - `type: "mcp_authentication_failed_error"`

        - `mcp_server_name: string`

          Name of the MCP server that failed authentication.

        - `message: string`

          Human-readable error description.

        - `retry_status: BetaManagedAgentsRetryStatusRetrying or BetaManagedAgentsRetryStatusExhausted or BetaManagedAgentsRetryStatusTerminal`

          What the client should do next.

          - `BetaManagedAgentsRetryStatusRetrying object`

            The server is retrying automatically. Client should wait; the same error type may fire again as retrying, then once as exhausted when the retry budget runs out.

          - `BetaManagedAgentsRetryStatusExhausted object`

            This turn is dead and the session returns to idle. Client may send a new prompt. User messages that the agent has not yet read stay queued for a later turn. If the session has `async_tools` enabled, it can stay `running` with no time limit. The client can send a new prompt before it goes idle, which can end open tool calls. It can also go idle with `requires_action` if a tool call still waits on the client.

          - `BetaManagedAgentsRetryStatusTerminal object`

            The session encountered a terminal error and will transition to `terminated` state.

      - `BetaManagedAgentsBillingErrorObject object`

        The caller's organization or workspace cannot make model requests — out of credits or spend limit reached. Retrying with the same credentials will not succeed; the caller must resolve the billing state.

        - `type: "billing_error"`

        - `message: string`

          Human-readable error description.

        - `retry_status: BetaManagedAgentsRetryStatusRetrying or BetaManagedAgentsRetryStatusExhausted or BetaManagedAgentsRetryStatusTerminal`

          What the client should do next.

          - `BetaManagedAgentsRetryStatusRetrying object`

            The server is retrying automatically. Client should wait; the same error type may fire again as retrying, then once as exhausted when the retry budget runs out.

          - `BetaManagedAgentsRetryStatusExhausted object`

            This turn is dead and the session returns to idle. Client may send a new prompt. User messages that the agent has not yet read stay queued for a later turn. If the session has `async_tools` enabled, it can stay `running` with no time limit. The client can send a new prompt before it goes idle, which can end open tool calls. It can also go idle with `requires_action` if a tool call still waits on the client.

          - `BetaManagedAgentsRetryStatusTerminal object`

            The session encountered a terminal error and will transition to `terminated` state.

      - `BetaManagedAgentsCredentialHostUnreachableErrorObject object`

        An `environment_variable` credential's `auth.networking.allowed_hosts` includes a host the environment's network policy does not permit.

        - `type: "credential_host_unreachable_error"`

        - `credential_id: string`

          ID of the affected credential.

        - `message: string`

          Human-readable error description.

        - `retry_status: BetaManagedAgentsRetryStatusRetrying or BetaManagedAgentsRetryStatusExhausted or BetaManagedAgentsRetryStatusTerminal`

          What the client should do next.

          - `BetaManagedAgentsRetryStatusRetrying object`

            The server is retrying automatically. Client should wait; the same error type may fire again as retrying, then once as exhausted when the retry budget runs out.

          - `BetaManagedAgentsRetryStatusExhausted object`

            This turn is dead and the session returns to idle. Client may send a new prompt. User messages that the agent has not yet read stay queued for a later turn. If the session has `async_tools` enabled, it can stay `running` with no time limit. The client can send a new prompt before it goes idle, which can end open tool calls. It can also go idle with `requires_action` if a tool call still waits on the client.

          - `BetaManagedAgentsRetryStatusTerminal object`

            The session encountered a terminal error and will transition to `terminated` state.

        - `vault_id: string`

          ID of the vault containing the affected credential.

      - `BetaManagedAgentsToolUseLimitReachedErrorObject object`

        The turn stopped at one of two limits on tool use, not because a request failed. One limit is on tool-use rounds (one model response that calls tools, plus running those tools, is one round). The other is on model responses in a row that each request a single tool call and are cut off by the model's output or context limit before the call is complete. None of those calls runs. `message` states the limit that applied. The thread goes idle with `stop_reason: retries_exhausted` (a child thread then terminates); the next `user.message` starts a new turn. If the session has `async_tools` enabled, the thread can stay `running` first. It can also go idle with `requires_action`, without terminating, if a tool call still waits on the client.

        - `type: "tool_use_limit_reached_error"`

        - `message: string`

          Human-readable error description.

        - `retry_status: BetaManagedAgentsRetryStatusRetrying or BetaManagedAgentsRetryStatusExhausted or BetaManagedAgentsRetryStatusTerminal`

          What the client should do next.

          - `BetaManagedAgentsRetryStatusRetrying object`

            The server is retrying automatically. Client should wait; the same error type may fire again as retrying, then once as exhausted when the retry budget runs out.

          - `BetaManagedAgentsRetryStatusExhausted object`

            This turn is dead and the session returns to idle. Client may send a new prompt. User messages that the agent has not yet read stay queued for a later turn. If the session has `async_tools` enabled, it can stay `running` with no time limit. The client can send a new prompt before it goes idle, which can end open tool calls. It can also go idle with `requires_action` if a tool call still waits on the client.

          - `BetaManagedAgentsRetryStatusTerminal object`

            The session encountered a terminal error and will transition to `terminated` state.

      - `BetaManagedAgentsCompactionLimitReachedErrorObject object`

        The turn stopped because the context was compacted the maximum number of times in a row without the model producing a message or a tool call, not because a request failed. The thread goes idle with `stop_reason: retries_exhausted` (a child thread then terminates); the next `user.message` starts a new turn. If the session has `async_tools` enabled, the thread can stay `running` first. It can also go idle with `requires_action`, without terminating, if a tool call still waits on the client.

        - `type: "compaction_limit_reached_error"`

        - `message: string`

          Human-readable error description.

        - `retry_status: BetaManagedAgentsRetryStatusRetrying or BetaManagedAgentsRetryStatusExhausted or BetaManagedAgentsRetryStatusTerminal`

          What the client should do next.

          - `BetaManagedAgentsRetryStatusRetrying object`

            The server is retrying automatically. Client should wait; the same error type may fire again as retrying, then once as exhausted when the retry budget runs out.

          - `BetaManagedAgentsRetryStatusExhausted object`

            This turn is dead and the session returns to idle. Client may send a new prompt. User messages that the agent has not yet read stay queued for a later turn. If the session has `async_tools` enabled, it can stay `running` with no time limit. The client can send a new prompt before it goes idle, which can end open tool calls. It can also go idle with `requires_action` if a tool call still waits on the client.

          - `BetaManagedAgentsRetryStatusTerminal object`

            The session encountered a terminal error and will transition to `terminated` state.

      - `BetaManagedAgentsRepositoryAuthenticationErrorObject object`

        The repository host rejected the credentials, or required credentials and received none.

        - `type: "repository_authentication_error"`

        - `message: string`

          Human-readable error description.

        - `repository_url: string or null`

          URL of the repository that could not be cloned. Null when it could not be identified.

        - `retry_status: BetaManagedAgentsRetryStatusRetrying or BetaManagedAgentsRetryStatusExhausted or BetaManagedAgentsRetryStatusTerminal`

          What the client should do next. Always `retrying`: the session keeps running without the repository.

          - `BetaManagedAgentsRetryStatusRetrying object`

            The server is retrying automatically. Client should wait; the same error type may fire again as retrying, then once as exhausted when the retry budget runs out.

          - `BetaManagedAgentsRetryStatusExhausted object`

            This turn is dead and the session returns to idle. Client may send a new prompt. User messages that the agent has not yet read stay queued for a later turn. If the session has `async_tools` enabled, it can stay `running` with no time limit. The client can send a new prompt before it goes idle, which can end open tool calls. It can also go idle with `requires_action` if a tool call still waits on the client.

          - `BetaManagedAgentsRetryStatusTerminal object`

            The session encountered a terminal error and will transition to `terminated` state.

      - `BetaManagedAgentsRepositoryForbiddenErrorObject object`

        The repository host refused access to the repository.

        - `type: "repository_forbidden_error"`

        - `message: string`

          Human-readable error description.

        - `repository_url: string or null`

          URL of the repository that could not be cloned. Null when it could not be identified.

        - `retry_status: BetaManagedAgentsRetryStatusRetrying or BetaManagedAgentsRetryStatusExhausted or BetaManagedAgentsRetryStatusTerminal`

          What the client should do next. Always `retrying`: the session keeps running without the repository.

          - `BetaManagedAgentsRetryStatusRetrying object`

            The server is retrying automatically. Client should wait; the same error type may fire again as retrying, then once as exhausted when the retry budget runs out.

          - `BetaManagedAgentsRetryStatusExhausted object`

            This turn is dead and the session returns to idle. Client may send a new prompt. User messages that the agent has not yet read stay queued for a later turn. If the session has `async_tools` enabled, it can stay `running` with no time limit. The client can send a new prompt before it goes idle, which can end open tool calls. It can also go idle with `requires_action` if a tool call still waits on the client.

          - `BetaManagedAgentsRetryStatusTerminal object`

            The session encountered a terminal error and will transition to `terminated` state.

      - `BetaManagedAgentsRepositoryNotFoundErrorObject object`

        The repository host reported the repository as not found.

        - `type: "repository_not_found_error"`

        - `message: string`

          Human-readable error description.

        - `repository_url: string or null`

          URL of the repository that could not be cloned. Null when it could not be identified.

        - `retry_status: BetaManagedAgentsRetryStatusRetrying or BetaManagedAgentsRetryStatusExhausted or BetaManagedAgentsRetryStatusTerminal`

          What the client should do next. Always `retrying`: the session keeps running without the repository.

          - `BetaManagedAgentsRetryStatusRetrying object`

            The server is retrying automatically. Client should wait; the same error type may fire again as retrying, then once as exhausted when the retry budget runs out.

          - `BetaManagedAgentsRetryStatusExhausted object`

            This turn is dead and the session returns to idle. Client may send a new prompt. User messages that the agent has not yet read stay queued for a later turn. If the session has `async_tools` enabled, it can stay `running` with no time limit. The client can send a new prompt before it goes idle, which can end open tool calls. It can also go idle with `requires_action` if a tool call still waits on the client.

          - `BetaManagedAgentsRetryStatusTerminal object`

            The session encountered a terminal error and will transition to `terminated` state.

      - `BetaManagedAgentsRepositoryCheckoutErrorObject object`

        The requested branch or commit does not exist in the repository.

        - `type: "repository_checkout_error"`

        - `message: string`

          Human-readable error description.

        - `repository_url: string or null`

          URL of the repository that could not be cloned. Null when it could not be identified.

        - `retry_status: BetaManagedAgentsRetryStatusRetrying or BetaManagedAgentsRetryStatusExhausted or BetaManagedAgentsRetryStatusTerminal`

          What the client should do next. Always `retrying`: the session keeps running without the repository.

          - `BetaManagedAgentsRetryStatusRetrying object`

            The server is retrying automatically. Client should wait; the same error type may fire again as retrying, then once as exhausted when the retry budget runs out.

          - `BetaManagedAgentsRetryStatusExhausted object`

            This turn is dead and the session returns to idle. Client may send a new prompt. User messages that the agent has not yet read stay queued for a later turn. If the session has `async_tools` enabled, it can stay `running` with no time limit. The client can send a new prompt before it goes idle, which can end open tool calls. It can also go idle with `requires_action` if a tool call still waits on the client.

          - `BetaManagedAgentsRetryStatusTerminal object`

            The session encountered a terminal error and will transition to `terminated` state.

      - `BetaManagedAgentsRepositoryCloneErrorObject object`

        The repository could not be cloned.

        - `type: "repository_clone_error"`

        - `message: string`

          Human-readable error description.

        - `repository_url: string or null`

          URL of the repository that could not be cloned. Null when it could not be identified.

        - `retry_status: BetaManagedAgentsRetryStatusRetrying or BetaManagedAgentsRetryStatusExhausted or BetaManagedAgentsRetryStatusTerminal`

          What the client should do next. Always `retrying`: the session keeps running without the repository.

          - `BetaManagedAgentsRetryStatusRetrying object`

            The server is retrying automatically. Client should wait; the same error type may fire again as retrying, then once as exhausted when the retry budget runs out.

          - `BetaManagedAgentsRetryStatusExhausted object`

            This turn is dead and the session returns to idle. Client may send a new prompt. User messages that the agent has not yet read stay queued for a later turn. If the session has `async_tools` enabled, it can stay `running` with no time limit. The client can send a new prompt before it goes idle, which can end open tool calls. It can also go idle with `requires_action` if a tool call still waits on the client.

          - `BetaManagedAgentsRetryStatusTerminal object`

            The session encountered a terminal error and will transition to `terminated` state.

      - `BetaManagedAgentsMediaDownloadFailedErrorObject object`

        The agent went on without an image or document, because its URL could not be downloaded.

        - `type: "media_download_failed_error"`

        - `content_index: number or null`

          The block's zero-based position in that event's `content`. Null when the position is not known.

          format: int32

        - `event_id: string or null`

          The `id` of the event whose `content` holds the block. Null when the event is not known.

        - `message: string`

          Human-readable error description.

        - `retry_status: BetaManagedAgentsRetryStatusRetrying or BetaManagedAgentsRetryStatusExhausted or BetaManagedAgentsRetryStatusTerminal`

          What the client should do next. Always `retrying`: the session keeps running without the content block.

          - `BetaManagedAgentsRetryStatusRetrying object`

            The server is retrying automatically. Client should wait; the same error type may fire again as retrying, then once as exhausted when the retry budget runs out.

          - `BetaManagedAgentsRetryStatusExhausted object`

            This turn is dead and the session returns to idle. Client may send a new prompt. User messages that the agent has not yet read stay queued for a later turn. If the session has `async_tools` enabled, it can stay `running` with no time limit. The client can send a new prompt before it goes idle, which can end open tool calls. It can also go idle with `requires_action` if a tool call still waits on the client.

          - `BetaManagedAgentsRetryStatusTerminal object`

            The session encountered a terminal error and will transition to `terminated` state.

      - `BetaManagedAgentsMediaProcessingFailedErrorObject object`

        The agent went on without an image or document, because its content could not be read.

        - `type: "media_processing_failed_error"`

        - `content_index: number or null`

          The block's zero-based position in that event's `content`. Null when the position is not known.

          format: int32

        - `event_id: string or null`

          The `id` of the event whose `content` holds the block. Null when the event is not known.

        - `message: string`

          Human-readable error description.

        - `retry_status: BetaManagedAgentsRetryStatusRetrying or BetaManagedAgentsRetryStatusExhausted or BetaManagedAgentsRetryStatusTerminal`

          What the client should do next. Always `retrying`: the session keeps running without the content block.

          - `BetaManagedAgentsRetryStatusRetrying object`

            The server is retrying automatically. Client should wait; the same error type may fire again as retrying, then once as exhausted when the retry budget runs out.

          - `BetaManagedAgentsRetryStatusExhausted object`

            This turn is dead and the session returns to idle. Client may send a new prompt. User messages that the agent has not yet read stay queued for a later turn. If the session has `async_tools` enabled, it can stay `running` with no time limit. The client can send a new prompt before it goes idle, which can end open tool calls. It can also go idle with `requires_action` if a tool call still waits on the client.

          - `BetaManagedAgentsRetryStatusTerminal object`

            The session encountered a terminal error and will transition to `terminated` state.

      - `BetaManagedAgentsImageDimensionsTooLargeErrorObject object`

        The agent went on without an image, because its width or height is over the limit. The limit is lower on a model request with many images.

        - `type: "image_dimensions_too_large_error"`

        - `content_index: number or null`

          The block's zero-based position in that event's `content`. Null when the position is not known.

          format: int32

        - `event_id: string or null`

          The `id` of the event whose `content` holds the block. Null when the event is not known.

        - `message: string`

          Human-readable error description.

        - `retry_status: BetaManagedAgentsRetryStatusRetrying or BetaManagedAgentsRetryStatusExhausted or BetaManagedAgentsRetryStatusTerminal`

          What the client should do next. Always `retrying`: the session keeps running without the content block.

          - `BetaManagedAgentsRetryStatusRetrying object`

            The server is retrying automatically. Client should wait; the same error type may fire again as retrying, then once as exhausted when the retry budget runs out.

          - `BetaManagedAgentsRetryStatusExhausted object`

            This turn is dead and the session returns to idle. Client may send a new prompt. User messages that the agent has not yet read stay queued for a later turn. If the session has `async_tools` enabled, it can stay `running` with no time limit. The client can send a new prompt before it goes idle, which can end open tool calls. It can also go idle with `requires_action` if a tool call still waits on the client.

          - `BetaManagedAgentsRetryStatusTerminal object`

            The session encountered a terminal error and will transition to `terminated` state.

      - `BetaManagedAgentsFileNotFoundErrorObject object`

        The agent went on without an image or document, because its File no longer exists or the session cannot access it.

        - `type: "file_not_found_error"`

        - `content_index: number or null`

          The block's zero-based position in that event's `content`. Null when the position is not known.

          format: int32

        - `event_id: string or null`

          The `id` of the event whose `content` holds the block. Null when the event is not known.

        - `message: string`

          Human-readable error description.

        - `retry_status: BetaManagedAgentsRetryStatusRetrying or BetaManagedAgentsRetryStatusExhausted or BetaManagedAgentsRetryStatusTerminal`

          What the client should do next. Always `retrying`: the session keeps running without the content block.

          - `BetaManagedAgentsRetryStatusRetrying object`

            The server is retrying automatically. Client should wait; the same error type may fire again as retrying, then once as exhausted when the retry budget runs out.

          - `BetaManagedAgentsRetryStatusExhausted object`

            This turn is dead and the session returns to idle. Client may send a new prompt. User messages that the agent has not yet read stay queued for a later turn. If the session has `async_tools` enabled, it can stay `running` with no time limit. The client can send a new prompt before it goes idle, which can end open tool calls. It can also go idle with `requires_action` if a tool call still waits on the client.

          - `BetaManagedAgentsRetryStatusTerminal object`

            The session encountered a terminal error and will transition to `terminated` state.

      - `BetaManagedAgentsMediaRejectedErrorObject object`

        The agent went on without an image or document, because a model request was rejected for a cause that has no type of its own. The image or document may be fine.

        - `type: "media_rejected_error"`

        - `content_index: number or null`

          The block's zero-based position in that event's `content`. Null when the position is not known.

          format: int32

        - `event_id: string or null`

          The `id` of the event whose `content` holds the block. Null when the event is not known.

        - `message: string`

          Human-readable error description.

        - `retry_status: BetaManagedAgentsRetryStatusRetrying or BetaManagedAgentsRetryStatusExhausted or BetaManagedAgentsRetryStatusTerminal`

          What the client should do next. Always `retrying`: the session keeps running without the content block.

          - `BetaManagedAgentsRetryStatusRetrying object`

            The server is retrying automatically. Client should wait; the same error type may fire again as retrying, then once as exhausted when the retry budget runs out.

          - `BetaManagedAgentsRetryStatusExhausted object`

            This turn is dead and the session returns to idle. Client may send a new prompt. User messages that the agent has not yet read stay queued for a later turn. If the session has `async_tools` enabled, it can stay `running` with no time limit. The client can send a new prompt before it goes idle, which can end open tool calls. It can also go idle with `requires_action` if a tool call still waits on the client.

          - `BetaManagedAgentsRetryStatusTerminal object`

            The session encountered a terminal error and will transition to `terminated` state.

    - `processed_at: string`

      Timestamp when the error occurred.

      format: date-time

  - `BetaManagedAgentsSessionStatusRescheduledEvent object`

    Indicates the session is recovering from an error state and is rescheduled for execution.

    - `type: "session.status_rescheduled"`

    - `id: string`

      Unique identifier for this event.

    - `processed_at: string`

      Timestamp of status change.

      format: date-time

  - `BetaManagedAgentsSessionStatusRunningEvent object`

    Indicates the session is actively running and the agent is working.

    - `type: "session.status_running"`

    - `id: string`

      Unique identifier for this event.

    - `processed_at: string`

      Timestamp of status change.

      format: date-time

  - `BetaManagedAgentsSessionStatusIdleEvent object`

    Indicates the agent has paused and is awaiting user input.

    - `type: "session.status_idle"`

    - `id: string`

      Unique identifier for this event.

    - `processed_at: string`

      Timestamp of status change.

      format: date-time

    - `stop_details: BetaManagedAgentsSessionRefusalStopDetails or null`

      Structured information about why the session stopped. `null` when there is nothing more to report.

      - `type: "refusal"`

      - `category: "cyber" or "bio" or "frontier_llm" or 3 more or null`

        The policy category that triggered the refusal, or `null` when there is no named category. New values can be added over time.

        - `"cyber"`

        - `"bio"`

        - `"frontier_llm"`

        - `"reasoning_extraction"`

        - `"general_harms"`

        - `"cryptanalysis"`

      - `explanation: string or null`

        Human-readable explanation of the refusal, or `null` when none is available. The wording can change, so do not parse it.

    - `stop_reason: BetaManagedAgentsSessionEndTurn or BetaManagedAgentsSessionRequiresAction or BetaManagedAgentsSessionRetriesExhausted or 2 more`

      - `BetaManagedAgentsSessionEndTurn object`

        The agent completed its turn naturally and is ready for the next user message.

        - `type: "end_turn"`

      - `BetaManagedAgentsSessionRequiresAction object`

        The agent is idle waiting on one or more blocking user-input events (tool confirmation, custom tool result, etc.). Resolving all of them transitions the session back to running. If the session has `async_tools` enabled, it can also go back to running after some of them are resolved, after an accepted `user.message`, or with no input from the client.

        - `type: "requires_action"`

        - `event_ids: array of string`

          The ids of events the agent is blocked on. Resolving fewer than all re-emits `session.status_idle` with the remainder. If the session has `async_tools` enabled, it can go to `running` first, and the next idle event can list other ids. Several idle events can list the same id, so execute each call only once.

      - `BetaManagedAgentsSessionRetriesExhausted object`

        The turn ended because repeated errors exhausted the retry budget or an error escalated to `retry_status: 'exhausted'`.

        - `type: "retries_exhausted"`

      - `BetaManagedAgentsSessionBudgetReached object`

        The agent stopped because the session's tracked list cost reached its budget, or because its usage includes a model with no list price (which the budget cannot measure). Raise the budget to continue — or, if raising is rejected because a model has no list price, remove the budget.

        - `type: "budget_reached"`

      - `BetaManagedAgentsSessionRefusal object`

        The turn ended because the model's response was refused, for example by a safety classifier.

        - `type: "refusal"`

  - `BetaManagedAgentsSessionStatusTerminatedEvent object`

    Indicates the session has terminated, either due to an error or completion.

    - `type: "session.status_terminated"`

    - `id: string`

      Unique identifier for this event.

    - `processed_at: string`

      Timestamp of status change.

      format: date-time

  - `BetaManagedAgentsSessionThreadCreatedEvent object`

    Emitted when a child thread is created. Written to the parent thread's output stream so clients observing the session see child creation.

    - `type: "session.thread_created"`

    - `id: string`

      Unique identifier for this event.

    - `agent_name: string`

      Name of the callable agent the thread runs.

    - `processed_at: string`

      Timestamp when the thread was created.

      format: date-time

    - `session_thread_id: string`

      Public `sthr_` ID of the newly created thread.

    - `workflow_run_id: string or null`

      Identifier of the workflow run that created the thread, or `null` for any other thread.

  - `BetaManagedAgentsSpanOutcomeEvaluationStartEvent object`

    Emitted when an outcome evaluation cycle begins.

    - `type: "span.outcome_evaluation_start"`

    - `id: string`

      Unique identifier for this event.

    - `iteration: number`

      0-indexed revision cycle. 0 is the first evaluation; 1 is the re-evaluation after the first revision; etc.

      format: int32

    - `outcome_id: string`

      The `outc_` ID of the outcome being evaluated.

    - `processed_at: string`

      Timestamp when outcome evaluation started.

      format: date-time

  - `BetaManagedAgentsSpanOutcomeEvaluationEndEvent object`

    Emitted when an outcome evaluation cycle completes. Carries the verdict and aggregate token usage. A verdict of `needs_revision` means another evaluation cycle follows; `satisfied`, `max_iterations_reached`, `failed`, or `interrupted` are terminal — no further evaluation cycles follow.

    - `type: "span.outcome_evaluation_end"`

    - `id: string`

      Unique identifier for this event.

    - `explanation: string`

      Human-readable explanation of the verdict. For `needs_revision`, describes which criteria failed and why.

    - `iteration: number`

      0-indexed revision cycle, matching the corresponding `span.outcome_evaluation_start`.

      format: int32

    - `outcome_evaluation_start_id: string`

      The id of the corresponding `span.outcome_evaluation_start` event.

    - `outcome_id: string`

      The `outc_` ID of the outcome being evaluated.

    - `processed_at: string`

      Timestamp when outcome evaluation ended.

      format: date-time

    - `result: string`

      Evaluation verdict. 'satisfied': criteria met, session goes idle. 'needs_revision': criteria not met, another revision cycle follows. 'max_iterations_reached': evaluation budget exhausted with criteria still unmet — one final acknowledgment turn follows before the session goes idle, but no further evaluation runs. 'failed': grader determined the rubric does not apply to the deliverables. 'interrupted': user sent an interrupt while evaluation was in progress.

    - `usage: BetaManagedAgentsSpanModelUsage`

      Aggregate token usage for this evaluation cycle. Sums across all grader model requests within the cycle.

      - `cache_creation_input_tokens: number`

        Tokens used to create prompt cache in this request.

        format: int32

      - `cache_read_input_tokens: number`

        Tokens read from prompt cache in this request.

        format: int32

      - `input_tokens: number`

        Input tokens consumed by this request.

        format: int32

      - `output_tokens: number`

        Output tokens generated by this request.

        format: int32

      - `speed: optional "standard" or "fast" or null`

        Inference speed tier this request actually ran at. Mirrors `usage.speed` on /v1/messages. Only present when the fast-mode beta is active.

        - `"standard"`

        - `"fast"`

  - `BetaManagedAgentsSpanModelRequestStartEvent object`

    Emitted when a model request is initiated by the agent.

    - `type: "span.model_request_start"`

    - `id: string`

      Unique identifier for this event.

    - `processed_at: string`

      Timestamp when the model request started.

      format: date-time

  - `BetaManagedAgentsSpanModelRequestEndEvent object`

    Emitted when a model request completes.

    - `type: "span.model_request_end"`

    - `id: string`

      Unique identifier for this event.

    - `is_error: boolean or null`

      Whether the model request resulted in an error.

    - `model_request_start_id: string`

      The id of the corresponding `span.model_request_start` event.

    - `model_usage: BetaManagedAgentsSpanModelUsage`

      Token usage for this model request.

    - `processed_at: string`

      Timestamp when the model request completed.

      format: date-time

  - `BetaManagedAgentsSpanOutcomeEvaluationOngoingEvent object`

    Periodic heartbeat emitted while an outcome evaluation cycle is in progress. Distinguishes 'evaluation is actively running' from 'evaluation is stuck' between the corresponding `span.outcome_evaluation_start` and `span.outcome_evaluation_end` events.

    - `type: "span.outcome_evaluation_ongoing"`

    - `id: string`

      Unique identifier for this event.

    - `iteration: number`

      0-indexed revision cycle, matching the corresponding `span.outcome_evaluation_start`.

      format: int32

    - `outcome_id: string`

      The `outc_` ID of the outcome being evaluated.

    - `processed_at: string`

      Timestamp when this heartbeat was emitted.

      format: date-time

  - `BetaManagedAgentsUserDefineOutcomeEvent object`

    Echo of a `user.define_outcome` input event. Carries the server-generated `outcome_id` that subsequent `span.outcome_evaluation_*` events reference.

    - `type: "user.define_outcome"`

    - `id: string`

      Unique identifier for this event.

    - `description: string`

      What the agent should produce. Copied from the input event.

    - `max_iterations: number or null`

      Evaluate-then-revise cycles before giving up. Default 3, max 20.

      format: int32

    - `outcome_id: string`

      Server-generated `outc_` ID for this outcome. Referenced by `span.outcome_evaluation_*` events and the session's `outcome_evaluations` list.

    - `processed_at: string`

      Timestamp when the outcome was accepted.

      format: date-time

    - `rubric: BetaManagedAgentsFileRubric or BetaManagedAgentsTextRubric`

      How to grade the outcome. File rubrics are currently resolved to their text content; clients should handle both variants.

      - `BetaManagedAgentsFileRubric object`

        Rubric referenced by a file uploaded via the Files API.

        - `type: "file"`

        - `file_id: string`

          ID of the rubric file.

      - `BetaManagedAgentsTextRubric object`

        Rubric content provided inline as text.

        - `type: "text"`

        - `content: string`

          Rubric content. Plain text or markdown — the grader treats it as freeform text.

  - `BetaManagedAgentsSessionDeletedEvent object`

    Emitted when a session has been deleted. Terminates any active event stream — no further events will be emitted for this session.

    - `type: "session.deleted"`

    - `id: string`

      Unique identifier for this event.

    - `processed_at: string`

      Timestamp when the session was deleted.

      format: date-time

  - `BetaManagedAgentsSessionThreadStatusRunningEvent object`

    A session thread has begun executing. Emitted on the thread's own stream and cross-posted to the primary stream for child threads.

    - `type: "session.thread_status_running"`

    - `id: string`

      Unique identifier for this event.

    - `agent_name: string`

      Name of the agent the thread runs.

    - `processed_at: string`

      Timestamp of the status transition.

      format: date-time

    - `session_thread_id: string`

      Public sthr_ ID of the thread that started running.

  - `BetaManagedAgentsSessionThreadStatusIdleEvent object`

    A session thread has yielded and is awaiting input. Emitted on the thread's own stream and cross-posted to the primary stream for child threads.

    - `type: "session.thread_status_idle"`

    - `id: string`

      Unique identifier for this event.

    - `agent_name: string`

      Name of the agent the thread runs.

    - `processed_at: string`

      Timestamp of the status transition.

      format: date-time

    - `session_thread_id: string`

      Public sthr_ ID of the thread that went idle.

    - `stop_details: BetaManagedAgentsSessionRefusalStopDetails or null`

      Structured information about why the thread stopped. `null` when there is nothing more to report.

    - `stop_reason: BetaManagedAgentsSessionEndTurn or BetaManagedAgentsSessionRequiresAction or BetaManagedAgentsSessionRetriesExhausted or 2 more`

      - `BetaManagedAgentsSessionEndTurn object`

        The agent completed its turn naturally and is ready for the next user message.

      - `BetaManagedAgentsSessionRequiresAction object`

        The agent is idle waiting on one or more blocking user-input events (tool confirmation, custom tool result, etc.). Resolving all of them transitions the session back to running. If the session has `async_tools` enabled, it can also go back to running after some of them are resolved, after an accepted `user.message`, or with no input from the client.

      - `BetaManagedAgentsSessionRetriesExhausted object`

        The turn ended because repeated errors exhausted the retry budget or an error escalated to `retry_status: 'exhausted'`.

      - `BetaManagedAgentsSessionBudgetReached object`

        The agent stopped because the session's tracked list cost reached its budget, or because its usage includes a model with no list price (which the budget cannot measure). Raise the budget to continue — or, if raising is rejected because a model has no list price, remove the budget.

      - `BetaManagedAgentsSessionRefusal object`

        The turn ended because the model's response was refused, for example by a safety classifier.

  - `BetaManagedAgentsSessionThreadStatusTerminatedEvent object`

    A session thread has terminated and will accept no further input. Emitted on the thread's own stream and cross-posted to the primary stream for child threads.

    - `type: "session.thread_status_terminated"`

    - `id: string`

      Unique identifier for this event.

    - `agent_name: string`

      Name of the agent the thread runs.

    - `processed_at: string`

      Timestamp of the status transition.

      format: date-time

    - `session_thread_id: string`

      Public sthr_ ID of the thread that terminated.

  - `BetaManagedAgentsUserToolResultEvent object`

    Event sent by the client providing the result of an agent-toolset tool execution. Only valid on `self_hosted` environments, where sandbox-routed tools are executed by the client rather than the server.

    - `type: "user.tool_result"`

    - `id: string`

      Unique identifier for this event.

    - `tool_use_id: string`

      The id of the `agent.tool_use` event this result corresponds to, which can be found in the last `session.status_idle` [event's](https://platform.claude.com/docs/en/api/beta/sessions/events/list?sdk=http#beta_managed_agents_session_requires_action.event_ids) `stop_reason.event_ids` field. If the session has `async_tools` enabled, the session may never enter the idle state, so watch for `agent.tool_use` events and not session status. Run a call only if its `evaluated_permission` is `allow`, or after a `user.tool_confirmation` allows it.

    - `content: optional array of BetaManagedAgentsTextBlock or BetaManagedAgentsImageBlock or BetaManagedAgentsDocumentBlock or BetaManagedAgentsSearchResultBlock`

      The result content returned by the tool.

      - `BetaManagedAgentsTextBlock object`

        Regular text content.

      - `BetaManagedAgentsImageBlock object`

        Image content specified directly as base64 data or as a reference via a URL.

      - `BetaManagedAgentsDocumentBlock object`

        Document content, either specified directly as base64 data, as text, or as a reference via a URL.

      - `BetaManagedAgentsSearchResultBlock object`

        A block containing a web search result.

    - `is_error: optional boolean or null`

      Whether the tool execution resulted in an error.

    - `processed_at: optional string or null`

      Timestamp when this result was processed.

      format: date-time

    - `session_thread_id: optional string or null`

      Set by the server to the subagent thread this result was routed to. Omitted when it was routed to the primary thread.

  - `BetaManagedAgentsSessionThreadStatusRescheduledEvent object`

    A session thread hit a transient error and is retrying automatically. Emitted on the thread's own stream and cross-posted to the primary stream for child threads.

    - `type: "session.thread_status_rescheduled"`

    - `id: string`

      Unique identifier for this event.

    - `agent_name: string`

      Name of the agent the thread runs.

    - `processed_at: string`

      Timestamp of the status transition.

      format: date-time

    - `session_thread_id: string`

      Public sthr_ ID of the thread that is retrying.

  - `BetaManagedAgentsSessionUpdatedEvent object`

    Emitted when an UpdateSession request changed at least one field. Carries only the fields that changed; absent fields were not part of the update. The new configuration applies from the next turn.

    - `type: "session.updated"`

    - `id: string`

      Unique identifier for this event.

    - `processed_at: string`

      Timestamp when the update was applied.

      format: date-time

    - `agent: optional BetaManagedAgentsSessionAgent or null`

      The session's effective agent configuration after the update. Present only when the update changed `agent` (tools or mcp_servers); when present it is the full materialised snapshot, not a diff.

      - `type: "agent"`

      - `id: string`

      - `description: string or null`

      - `execution_identity: BetaManagedAgentsExecutionIdentity`

        Execution principal snapshotted from the agent at session creation. Always present; `{"type": "service_account"}` when runs carry no customer-named principal.

        - `BetaManagedAgentsAWSRoleExecutionIdentity object`

          An AWS IAM role principal as returned in API responses.

          - `type: "aws_role"`

          - `role_arn: string`

            The IAM role's ARN.

        - `BetaManagedAgentsServiceAccountExecutionIdentity object`

          The Anthropic-managed service account as returned in API responses.

          - `type: "service_account"`

      - `mcp_servers: array of BetaManagedAgentsMCPServerURLDefinition`

        - `type: "url"`

        - `name: string`

        - `url: string`

      - `model: BetaManagedAgentsModelConfig`

        Model identifier and configuration.

        - `id: BetaManagedAgentsModel`

          The model that will power your agent.

          See [models](https://docs.anthropic.com/en/docs/models-overview) for additional details and options.

          - `"claude-opus-5-6"`

            Powerful intelligence for coding, knowledge work, and long-running agents

          - `"claude-sonnet-5-6"`

            Efficient model for coding and agents

          - `"claude-fable-5-2"`

            Built for the most ambitious work in coding, enterprise workflows, and the sciences

          - `"claude-haiku-5-5"`

            Fastest model for high-volume, real-time tasks

          - `"claude-sonnet-5-5"`

            Efficient model for coding and agents

          - `"claude-opus-5-5"`

            Powerful intelligence for coding, knowledge work, and long-running agents

          - `"claude-fable-5-1"`

            Frontier intelligence for ambitious tasks across coding, scientific discovery, and enterprise workflows

          - `"claude-sonnet-5"`

            Efficient model for coding and agents

          - `"claude-fable-5"`

            Next generation of intelligence for the hardest knowledge work and coding problems

          - `"claude-opus-5"`

            Powerful intelligence for long-running agents and coding

          - `"claude-opus-4-8"`

            Powerful intelligence for long-running agents and coding

          - `"claude-opus-4-7"`

            Powerful intelligence for long-running agents and coding

          - `"claude-opus-4-6"`

            Powerful intelligence for long-running agents and coding

          - `"claude-sonnet-4-6"`

            Best combination of speed and intelligence

          - `"claude-haiku-4-5"`

          - `"claude-haiku-4-5-20251001"`

          - `"claude-opus-4-5"`

            **Deprecated**: Will reach end-of-life on January 22, 2027. Please migrate to claude-opus-5-5. Visit https://docs.anthropic.com/en/docs/resources/model-deprecations for more information.

            Powerful intelligence for long-running agents and coding

          - `"claude-opus-4-5-20251101"`

            **Deprecated**: Will reach end-of-life on January 22, 2027. Please migrate to claude-opus-5-5. Visit https://docs.anthropic.com/en/docs/resources/model-deprecations for more information.

            Powerful intelligence for long-running agents and coding

          - `string`

        - `effort: optional BetaManagedAgentsEffortLow or BetaManagedAgentsEffortMedium or BetaManagedAgentsEffortHigh or 2 more`

          How hard Claude works on each inference call. One of `low`, `medium`, `high`, `xhigh`, `max`. Always present; resolved to the per-model default at save time when not supplied.

          - `BetaManagedAgentsEffortLow object`

            Low effort. Favors latency over reasoning depth.

            - `type: "low"`

          - `BetaManagedAgentsEffortMedium object`

            Medium effort. Balances latency and reasoning depth.

            - `type: "medium"`

          - `BetaManagedAgentsEffortHigh object`

            High effort. Favors reasoning depth.

            - `type: "high"`

          - `BetaManagedAgentsEffortXHigh object`

            Extra-high effort. Not all models accept this level.

            - `type: "xhigh"`

          - `BetaManagedAgentsEffortMax object`

            Maximum effort. Favors reasoning depth over latency.

            - `type: "max"`

        - `inference_geo: optional string`

          Geographic region for model inference. When unset, requests fall through to the workspace's default_inference_geo.

        - `speed: optional "standard" or "fast"`

          Inference speed mode. `fast` provides significantly faster output token generation at premium pricing. Defaults to `standard`. Not all models support `fast`; invalid combinations are rejected at create time.

          - `"standard"`

          - `"fast"`

      - `multiagent: BetaManagedAgentsSessionMultiagent or null`

        Resolved multiagent orchestration configuration. Null when the agent is single-threaded.

        - `BetaManagedAgentsSessionMultiagentCoordinator object`

          Resolved coordinator topology with full agent definitions for each roster member.

          - `type: "coordinator"`

          - `agents: array of BetaManagedAgentsSessionThreadAgent or BetaManagedAgentsAdvisor`

            Full `agent` definitions the coordinator may spawn as session threads.

            - `BetaManagedAgentsSessionThreadAgent object`

              Resolved `agent` definition for a single `session_thread`. Snapshot of the agent at thread creation time. The multiagent roster is not repeated here; read it from `Session.agent`.

              - `type: "agent"`

              - `id: string`

              - `description: string or null`

              - `execution_identity: BetaManagedAgentsExecutionIdentity`

                Execution principal snapshotted from the agent at session creation. Always present; `{"type": "service_account"}` when runs carry no customer-named principal.

              - `mcp_servers: array of BetaManagedAgentsMCPServerURLDefinition`

                - `type: "url"`

                - `name: string`

                - `url: string`

              - `model: BetaManagedAgentsModelConfig`

                Model identifier and configuration.

              - `name: string`

              - `skills: array of BetaManagedAgentsAnthropicSkill or BetaManagedAgentsCustomSkill`

                - `BetaManagedAgentsAnthropicSkill object`

                  A resolved Anthropic-managed skill.

                  - `type: "anthropic"`

                  - `skill_id: string`

                  - `version: string`

                - `BetaManagedAgentsCustomSkill object`

                  A resolved user-created custom skill.

                  - `type: "custom"`

                  - `skill_id: string`

                  - `version: string`

              - `system: string or null`

              - `tools: array of BetaManagedAgentsAgentToolset20260401 or BetaManagedAgentsMCPToolset or BetaManagedAgentsCustomTool`

                - `BetaManagedAgentsAgentToolset20260401 object`

                  - `type: "agent_toolset_20260401"`

                  - `configs: array of BetaManagedAgentsAgentToolConfig`

                    - `BetaManagedAgentsBashToolConfig object`

                      Configuration for the bash tool.

                      - `type: "bash"`

                      - `enabled: boolean`

                      - `name: "bash"`

                      - `permission_policy: BetaManagedAgentsAlwaysAllowPolicy or BetaManagedAgentsAlwaysAskPolicy or BetaManagedAgentsAutoPolicy`

                        Permission policy for tool execution.

                        - `BetaManagedAgentsAlwaysAllowPolicy object`

                          Tool calls are automatically approved without user confirmation.

                          - `type: "always_allow"`

                        - `BetaManagedAgentsAlwaysAskPolicy object`

                          Tool calls require user confirmation before execution.

                          - `type: "always_ask"`

                        - `BetaManagedAgentsAutoPolicy object`

                          The server decides each tool call individually: it judges, from the tool, its input, and the session content so far, whether the call is safe to execute or high-risk, and evaluates it to allow when judged safe and to deny when judged high-risk. A call the server cannot reach a judgement on evaluates to ask, or for some causes to deny, for example when the organization is out of credits or has reached a spend limit.

                          - `type: "auto"`

                    - `BetaManagedAgentsEditToolConfig object`

                      Configuration for the edit tool.

                      - `type: "edit"`

                      - `enabled: boolean`

                      - `name: "edit"`

                      - `permission_policy: BetaManagedAgentsAlwaysAllowPolicy or BetaManagedAgentsAlwaysAskPolicy or BetaManagedAgentsAutoPolicy`

                        Permission policy for tool execution.

                        - `BetaManagedAgentsAlwaysAllowPolicy object`

                          Tool calls are automatically approved without user confirmation.

                        - `BetaManagedAgentsAlwaysAskPolicy object`

                          Tool calls require user confirmation before execution.

                        - `BetaManagedAgentsAutoPolicy object`

                          The server decides each tool call individually: it judges, from the tool, its input, and the session content so far, whether the call is safe to execute or high-risk, and evaluates it to allow when judged safe and to deny when judged high-risk. A call the server cannot reach a judgement on evaluates to ask, or for some causes to deny, for example when the organization is out of credits or has reached a spend limit.

                    - `BetaManagedAgentsReadToolConfig object`

                      Configuration for the read tool.

                      - `type: "read"`

                      - `enabled: boolean`

                      - `name: "read"`

                      - `permission_policy: BetaManagedAgentsAlwaysAllowPolicy or BetaManagedAgentsAlwaysAskPolicy or BetaManagedAgentsAutoPolicy`

                        Permission policy for tool execution.

                        - `BetaManagedAgentsAlwaysAllowPolicy object`

                          Tool calls are automatically approved without user confirmation.

                        - `BetaManagedAgentsAlwaysAskPolicy object`

                          Tool calls require user confirmation before execution.

                        - `BetaManagedAgentsAutoPolicy object`

                          The server decides each tool call individually: it judges, from the tool, its input, and the session content so far, whether the call is safe to execute or high-risk, and evaluates it to allow when judged safe and to deny when judged high-risk. A call the server cannot reach a judgement on evaluates to ask, or for some causes to deny, for example when the organization is out of credits or has reached a spend limit.

                    - `BetaManagedAgentsWriteToolConfig object`

                      Configuration for the write tool.

                      - `type: "write"`

                      - `enabled: boolean`

                      - `name: "write"`

                      - `permission_policy: BetaManagedAgentsAlwaysAllowPolicy or BetaManagedAgentsAlwaysAskPolicy or BetaManagedAgentsAutoPolicy`

                        Permission policy for tool execution.

                        - `BetaManagedAgentsAlwaysAllowPolicy object`

                          Tool calls are automatically approved without user confirmation.

                        - `BetaManagedAgentsAlwaysAskPolicy object`

                          Tool calls require user confirmation before execution.

                        - `BetaManagedAgentsAutoPolicy object`

                          The server decides each tool call individually: it judges, from the tool, its input, and the session content so far, whether the call is safe to execute or high-risk, and evaluates it to allow when judged safe and to deny when judged high-risk. A call the server cannot reach a judgement on evaluates to ask, or for some causes to deny, for example when the organization is out of credits or has reached a spend limit.

                    - `BetaManagedAgentsGlobToolConfig object`

                      Configuration for the glob tool.

                      - `type: "glob"`

                      - `enabled: boolean`

                      - `name: "glob"`

                      - `permission_policy: BetaManagedAgentsAlwaysAllowPolicy or BetaManagedAgentsAlwaysAskPolicy or BetaManagedAgentsAutoPolicy`

                        Permission policy for tool execution.

                        - `BetaManagedAgentsAlwaysAllowPolicy object`

                          Tool calls are automatically approved without user confirmation.

                        - `BetaManagedAgentsAlwaysAskPolicy object`

                          Tool calls require user confirmation before execution.

                        - `BetaManagedAgentsAutoPolicy object`

                          The server decides each tool call individually: it judges, from the tool, its input, and the session content so far, whether the call is safe to execute or high-risk, and evaluates it to allow when judged safe and to deny when judged high-risk. A call the server cannot reach a judgement on evaluates to ask, or for some causes to deny, for example when the organization is out of credits or has reached a spend limit.

                    - `BetaManagedAgentsGrepToolConfig object`

                      Configuration for the grep tool.

                      - `type: "grep"`

                      - `enabled: boolean`

                      - `name: "grep"`

                      - `permission_policy: BetaManagedAgentsAlwaysAllowPolicy or BetaManagedAgentsAlwaysAskPolicy or BetaManagedAgentsAutoPolicy`

                        Permission policy for tool execution.

                        - `BetaManagedAgentsAlwaysAllowPolicy object`

                          Tool calls are automatically approved without user confirmation.

                        - `BetaManagedAgentsAlwaysAskPolicy object`

                          Tool calls require user confirmation before execution.

                        - `BetaManagedAgentsAutoPolicy object`

                          The server decides each tool call individually: it judges, from the tool, its input, and the session content so far, whether the call is safe to execute or high-risk, and evaluates it to allow when judged safe and to deny when judged high-risk. A call the server cannot reach a judgement on evaluates to ask, or for some causes to deny, for example when the organization is out of credits or has reached a spend limit.

                    - `BetaManagedAgentsWebFetchToolConfig object`

                      Configuration for the web_fetch tool.

                      - `type: "web_fetch"`

                      - `enabled: boolean`

                      - `name: "web_fetch"`

                      - `permission_policy: BetaManagedAgentsAlwaysAllowPolicy or BetaManagedAgentsAlwaysAskPolicy or BetaManagedAgentsAutoPolicy`

                        Permission policy for tool execution.

                        - `BetaManagedAgentsAlwaysAllowPolicy object`

                          Tool calls are automatically approved without user confirmation.

                        - `BetaManagedAgentsAlwaysAskPolicy object`

                          Tool calls require user confirmation before execution.

                        - `BetaManagedAgentsAutoPolicy object`

                          The server decides each tool call individually: it judges, from the tool, its input, and the session content so far, whether the call is safe to execute or high-risk, and evaluates it to allow when judged safe and to deny when judged high-risk. A call the server cannot reach a judgement on evaluates to ask, or for some causes to deny, for example when the organization is out of credits or has reached a spend limit.

                      - `url_sources: BetaManagedAgentsWebFetchURLSources or null`

                        Which sources contribute URLs the tool may fetch, always in the object form. Null when not set, which allows every source.

                        - `client_tool_results: BetaManagedAgentsWebFetchURLSourceToolFilter or null`

                          Which custom tools' results contribute URLs that may be fetched. Null when not set, which allows every custom tool's results.

                          - `BetaManagedAgentsWebFetchURLSourceAll object`

                            Every URL from this source may be fetched. This is the default.

                            - `type: "all"`

                          - `BetaManagedAgentsWebFetchURLSourceNone object`

                            This source contributes no URLs that may be fetched.

                            - `type: "none"`

                          - `BetaManagedAgentsWebFetchURLSourceOnly object`

                            Only the named tools' results contribute URLs that may be fetched.

                            - `type: "only"`

                            - `tools: array of BetaManagedAgentsWebFetchURLSourceToolReference`

                              The tools whose results contribute. Between 1 and 128 entries, each with a different name. An empty list is rejected; use "none" to allow no tool's results.

                              - `type: "tool_reference"`

                                Must be "tool_reference".

                              - `name: string`

                                Name of the tool. Compared exactly, so upper and lower case letters are different.

                                minLength: 1, maxLength: 128

                          - `BetaManagedAgentsWebFetchURLSourceExcept object`

                            Every tool's results contribute URLs that may be fetched, except the named tools' results.

                            - `type: "except"`

                            - `tools: array of BetaManagedAgentsWebFetchURLSourceToolReference`

                              The tools whose results do not contribute. Between 1 and 128 entries, each with a different name. An empty list is rejected; use "all" to leave out no tool's results.

                              - `type: "tool_reference"`

                                Must be "tool_reference".

                              - `name: string`

                                Name of the tool. Compared exactly, so upper and lower case letters are different.

                                minLength: 1, maxLength: 128

                        - `server_tool_results: BetaManagedAgentsWebFetchURLSourceToolFilter or null`

                          Which of the web_search and web_fetch tools' results contribute URLs that may be fetched. Null when not set, which allows both.

                        - `user_input: BetaManagedAgentsWebFetchURLSourceUserInput or null`

                          Whether URLs in the text of user messages may be fetched. Null when not set, which allows them.

                          - `BetaManagedAgentsWebFetchURLSourceAll object`

                            Every URL from this source may be fetched. This is the default.

                          - `BetaManagedAgentsWebFetchURLSourceNone object`

                            This source contributes no URLs that may be fetched.

                      - `allowed_domains: optional array of string`

                      - `blocked_domains: optional array of string`

                      - `max_content_tokens: optional number or null`

                        format: int32

                    - `BetaManagedAgentsWebSearchToolConfig object`

                      Configuration for the web_search tool.

                      - `type: "web_search"`

                      - `enabled: boolean`

                      - `name: "web_search"`

                      - `permission_policy: BetaManagedAgentsAlwaysAllowPolicy or BetaManagedAgentsAlwaysAskPolicy or BetaManagedAgentsAutoPolicy`

                        Permission policy for tool execution.

                        - `BetaManagedAgentsAlwaysAllowPolicy object`

                          Tool calls are automatically approved without user confirmation.

                        - `BetaManagedAgentsAlwaysAskPolicy object`

                          Tool calls require user confirmation before execution.

                        - `BetaManagedAgentsAutoPolicy object`

                          The server decides each tool call individually: it judges, from the tool, its input, and the session content so far, whether the call is safe to execute or high-risk, and evaluates it to allow when judged safe and to deny when judged high-risk. A call the server cannot reach a judgement on evaluates to ask, or for some causes to deny, for example when the organization is out of credits or has reached a spend limit.

                      - `allowed_domains: optional array of string`

                      - `blocked_domains: optional array of string`

                      - `user_location: optional BetaManagedAgentsUserLocation or null`

                        Approximate user location for search result localization.

                        - `type: "approximate"`

                          Location precision. Only "approximate" is supported.

                        - `city: optional string or null`

                          City name.

                          minLength: 1, maxLength: 255

                        - `country: optional string or null`

                          Two-letter ISO 3166-1 country code, uppercase.

                          pattern: ^[A-Z]{2}$

                        - `region: optional string or null`

                          Region or state name.

                          minLength: 1, maxLength: 255

                        - `timezone: optional string or null`

                          IANA timezone identifier, e.g. "America/Los_Angeles".

                          minLength: 1, maxLength: 255

                  - `default_config: BetaManagedAgentsAgentToolsetDefaultConfig`

                    Resolved default configuration for agent tools.

                    - `enabled: boolean`

                    - `permission_policy: BetaManagedAgentsAlwaysAllowPolicy or BetaManagedAgentsAlwaysAskPolicy or BetaManagedAgentsAutoPolicy`

                      Permission policy for tool execution.

                      - `BetaManagedAgentsAlwaysAllowPolicy object`

                        Tool calls are automatically approved without user confirmation.

                      - `BetaManagedAgentsAlwaysAskPolicy object`

                        Tool calls require user confirmation before execution.

                      - `BetaManagedAgentsAutoPolicy object`

                        The server decides each tool call individually: it judges, from the tool, its input, and the session content so far, whether the call is safe to execute or high-risk, and evaluates it to allow when judged safe and to deny when judged high-risk. A call the server cannot reach a judgement on evaluates to ask, or for some causes to deny, for example when the organization is out of credits or has reached a spend limit.

                - `BetaManagedAgentsMCPToolset object`

                  - `type: "mcp_toolset"`

                  - `configs: array of BetaManagedAgentsMCPToolConfig`

                    - `enabled: boolean`

                    - `name: string`

                    - `permission_policy: BetaManagedAgentsAlwaysAllowPolicy or BetaManagedAgentsAlwaysAskPolicy or BetaManagedAgentsAutoPolicy`

                      Permission policy for tool execution.

                      - `BetaManagedAgentsAlwaysAllowPolicy object`

                        Tool calls are automatically approved without user confirmation.

                      - `BetaManagedAgentsAlwaysAskPolicy object`

                        Tool calls require user confirmation before execution.

                      - `BetaManagedAgentsAutoPolicy object`

                        The server decides each tool call individually: it judges, from the tool, its input, and the session content so far, whether the call is safe to execute or high-risk, and evaluates it to allow when judged safe and to deny when judged high-risk. A call the server cannot reach a judgement on evaluates to ask, or for some causes to deny, for example when the organization is out of credits or has reached a spend limit.

                  - `default_config: BetaManagedAgentsMCPToolsetDefaultConfig`

                    Resolved default configuration for all tools from an MCP server.

                    - `enabled: boolean`

                    - `permission_policy: BetaManagedAgentsAlwaysAllowPolicy or BetaManagedAgentsAlwaysAskPolicy or BetaManagedAgentsAutoPolicy`

                      Permission policy for tool execution.

                      - `BetaManagedAgentsAlwaysAllowPolicy object`

                        Tool calls are automatically approved without user confirmation.

                      - `BetaManagedAgentsAlwaysAskPolicy object`

                        Tool calls require user confirmation before execution.

                      - `BetaManagedAgentsAutoPolicy object`

                        The server decides each tool call individually: it judges, from the tool, its input, and the session content so far, whether the call is safe to execute or high-risk, and evaluates it to allow when judged safe and to deny when judged high-risk. A call the server cannot reach a judgement on evaluates to ask, or for some causes to deny, for example when the organization is out of credits or has reached a spend limit.

                  - `mcp_server_name: string`

                - `BetaManagedAgentsCustomTool object`

                  A custom tool as returned in API responses.

                  - `type: "custom"`

                  - `description: string`

                  - `input_schema: BetaManagedAgentsCustomToolInputSchema`

                    JSON Schema for custom tool input parameters.

                    - `type: "object"`

                    - `properties: optional map[unknown] or null`

                    - `required: optional array of string or null`

                  - `name: string`

                  - `permission_policy: optional BetaManagedAgentsAlwaysAllowPolicy or BetaManagedAgentsAlwaysAskPolicy or BetaManagedAgentsAutoPolicy`

                    Permission policy for this tool. Can be absent when none was set, which means always_allow.

                    - `BetaManagedAgentsAlwaysAllowPolicy object`

                      Tool calls are automatically approved without user confirmation.

                    - `BetaManagedAgentsAlwaysAskPolicy object`

                      Tool calls require user confirmation before execution.

                    - `BetaManagedAgentsAutoPolicy object`

                      The server decides each tool call individually: it judges, from the tool, its input, and the session content so far, whether the call is safe to execute or high-risk, and evaluates it to allow when judged safe and to deny when judged high-risk. A call the server cannot reach a judgement on evaluates to ask, or for some causes to deny, for example when the organization is out of credits or has reached a spend limit.

              - `version: number`

                format: int32

            - `BetaManagedAgentsAdvisor object`

              Platform advisor roster entry: a model the session's primary thread may consult mid-turn.

              - `type: "advisor"`

              - `model: string`

                The advisor model id.

        - `BetaManagedAgentsSessionMultiagent20261001 object`

          Resolved multiagent configuration with three members, as copied to the `session` at creation.

          - `type: "multiagent_20261001"`

          - `advisor: BetaManagedAgentsMultiagentAdvisor`

            Whether the session's primary thread can consult an advisor model.

            - `BetaManagedAgentsMultiagentAdvisorEnabled object`

              The session's primary thread can consult `model` mid-turn.

              - `type: "enabled"`

              - `model: string`

                The advisor model id.

            - `BetaManagedAgentsMultiagentAdvisorDisabled object`

              The agent has no advisor.

              - `type: "disabled"`

          - `subagents: BetaManagedAgentsSessionMultiagentSubagents`

            Whether the agent can spawn session threads.

            - `BetaManagedAgentsSessionMultiagentSubagentsEnabled object`

              The agent can spawn session threads.

              - `type: "enabled"`

              - `inline_agents: BetaManagedAgentsMultiagentInlineAgents`

                Whether the agent can define inline agents, which are not saved, when it spawns session threads.

                - `BetaManagedAgentsMultiagentInlineAgentsEnabled object`

                  The agent can define inline agents.

                  - `type: "enabled"`

                - `BetaManagedAgentsMultiagentInlineAgentsDisabled object`

                  The agent cannot define inline agents.

                  - `type: "disabled"`

              - `predefined_agents: array of BetaManagedAgentsSessionThreadAgent`

                Full `agent` definitions of the predefined agents, which are saved agents that this agent can spawn as session threads.

                - `type: "agent"`

                - `id: string`

                - `description: string or null`

                - `execution_identity: BetaManagedAgentsExecutionIdentity`

                  Execution principal snapshotted from the agent at session creation. Always present; `{"type": "service_account"}` when runs carry no customer-named principal.

                - `mcp_servers: array of BetaManagedAgentsMCPServerURLDefinition`

                - `model: BetaManagedAgentsModelConfig`

                  Model identifier and configuration.

                - `name: string`

                - `skills: array of BetaManagedAgentsAnthropicSkill or BetaManagedAgentsCustomSkill`

                - `system: string or null`

                - `tools: array of BetaManagedAgentsAgentToolset20260401 or BetaManagedAgentsMCPToolset or BetaManagedAgentsCustomTool`

                - `version: number`

                  format: int32

            - `BetaManagedAgentsMultiagentSubagentsDisabled object`

              The agent cannot spawn session threads.

              - `type: "disabled"`

          - `workflows: BetaManagedAgentsSessionMultiagentWorkflows`

            Whether the agent can start workflow runs.

            - `BetaManagedAgentsSessionMultiagentWorkflowsEnabled object`

              The agent can start workflow runs.

              - `type: "enabled"`

              - `inline_agents: BetaManagedAgentsMultiagentInlineAgents`

                Whether a run's plan can define inline agents, which are not saved.

              - `predefined_agents: array of BetaManagedAgentsSessionThreadAgent`

                Full `agent` definitions of the predefined agents, which are saved agents that a run's plan can use.

                - `type: "agent"`

                - `id: string`

                - `description: string or null`

                - `execution_identity: BetaManagedAgentsExecutionIdentity`

                  Execution principal snapshotted from the agent at session creation. Always present; `{"type": "service_account"}` when runs carry no customer-named principal.

                - `mcp_servers: array of BetaManagedAgentsMCPServerURLDefinition`

                - `model: BetaManagedAgentsModelConfig`

                  Model identifier and configuration.

                - `name: string`

                - `skills: array of BetaManagedAgentsAnthropicSkill or BetaManagedAgentsCustomSkill`

                - `system: string or null`

                - `tools: array of BetaManagedAgentsAgentToolset20260401 or BetaManagedAgentsMCPToolset or BetaManagedAgentsCustomTool`

                - `version: number`

                  format: int32

            - `BetaManagedAgentsMultiagentWorkflowsDisabled object`

              The agent cannot start workflow runs.

              - `type: "disabled"`

      - `name: string`

      - `skills: array of BetaManagedAgentsAnthropicSkill or BetaManagedAgentsCustomSkill`

        - `BetaManagedAgentsAnthropicSkill object`

          A resolved Anthropic-managed skill.

        - `BetaManagedAgentsCustomSkill object`

          A resolved user-created custom skill.

      - `system: string or null`

      - `tools: array of BetaManagedAgentsAgentToolset20260401 or BetaManagedAgentsMCPToolset or BetaManagedAgentsCustomTool`

        - `BetaManagedAgentsAgentToolset20260401 object`

        - `BetaManagedAgentsMCPToolset object`

        - `BetaManagedAgentsCustomTool object`

          A custom tool as returned in API responses.

      - `version: number`

        format: int32

    - `budget: optional BetaManagedAgentsBudgetLimit or null`

      The session's budget after the update: the new budget when set or replaced, or null when the update removed it. Present only when the update changed the budget.

      - `type: "limit"`

      - `max_list_cost: BetaMonetaryAmount`

        Maximum list cost the session may accrue. List price is used regardless of any negotiated discount, so the cap fires at or before the actual charge.

        - `amount: string`

          Amount in minor units of the currency, as an integer decimal string with no leading zeros: "2500" is $25.00 and "50" is fifty cents. A string rather than a number so no float rounding is ever applied.

          maxLength: 19, pattern: ^(0|[1-9]\d*)$

        - `currency: BetaCurrency`

          Uppercase ISO-4217 currency code. `USD` is the only currency currently supported; the accepted set is closed and grows only when a new currency is priced.

    - `metadata: optional map[string]`

      The session's full metadata bag after the update. Present when the update set non-empty metadata; absent when metadata was unchanged or cleared to empty.

    - `title: optional string or null`

      The session's new title. Present only when the update changed it.

  - `BetaManagedAgentsSystemMessageEvent object`

    A mid-conversation system message event. Carries system-role content that is appended to the session as a `role: "system"` turn.

    - `type: "system.message"`

    - `id: string`

      Unique identifier for this event.

    - `content: array of BetaManagedAgentsSystemContentBlock`

      System content blocks. Text-only.

      - `type: "text"`

      - `text: string`

        The text content.

        minLength: 1

    - `processed_at: optional string or null`

      Timestamp when this system message was processed.

      format: date-time

  - `BetaManagedAgentsSessionUsageEvent object`

    Periodic snapshot of the session's cumulative usage and tracked list cost.

    - `type: "session.usage"`

    - `id: string`

      Unique identifier for this event.

    - `processed_at: string`

      Timestamp when the snapshot was taken.

      format: date-time

    - `usage: BetaManagedAgentsSessionUsageSnapshot`

      The session's cumulative usage at the snapshot time.

      - `active_seconds: optional number`

        Cumulative time in seconds during which the session had at least one thread in running status. Overlapping activity from concurrent threads is counted once. This is the duration the session's runtime cost is priced on.

        format: double

      - `cache_creation: optional BetaManagedAgentsCacheCreationUsage`

        Tokens used to create prompt cache entries, broken down by cache TTL.

        - `ephemeral_1h_input_tokens: optional number`

          Tokens used to create 1-hour ephemeral cache entries.

          format: int64

        - `ephemeral_5m_input_tokens: optional number`

          Tokens used to create 5-minute ephemeral cache entries.

          format: int64

      - `cache_read_input_tokens: optional number`

        Total tokens read from prompt cache.

        format: int64

      - `input_tokens: optional number`

        Total input tokens consumed across all turns.

        format: int64

      - `list_cost: optional BetaMonetaryAmount`

        Cumulative list cost of the session across all turns, priced at public list rates.

      - `output_tokens: optional number`

        Total output tokens generated across all turns.

        format: int64

      - `server_tool_use: optional BetaManagedAgentsServerToolUsage`

        Cumulative server-executed tool usage across all turns.

        - `web_fetch_requests: optional number`

          Number of server-executed web fetch requests.

          format: int32

        - `web_search_requests: optional number`

          Number of server-executed web search requests.

          format: int32

    - `budget: optional BetaManagedAgentsBudgetLimit or null`

      The session's configured budget at the snapshot time, or null when the session has no budget.

  - `BetaManagedAgentsWorkflowRunCreatedEvent object`

    A workflow run was created. A workflow run is background work that the session's agent starts. Emitted once per run, before the run's other `workflow_run.*` events.

    - `type: "workflow_run.created"`

    - `id: string`

      Unique identifier for this event.

    - `description: string or null`

      Description that the agent gave the run, passed on as written, or `null` if it gave none.

    - `name: string`

      Name that the agent gave the run, passed on as written, or a name that the server assigned.

    - `phases: array of BetaManagedAgentsWorkflowRunPhase`

      The phases that the run's plan declares, in the plan's order. Can be empty.

      - `id: string`

        Unique identifier for the phase.

      - `description: string or null`

        Description that the agent gave the phase, passed on as written, or `null` if it gave none.

      - `name: string`

        Name that the agent gave the phase, passed on as written.

    - `processed_at: string`

      Timestamp when this event was processed.

      format: date-time

    - `workflow_run_id: string`

      Identifier of the run. The same value is on all of the run's `workflow_run.*` events.

  - `BetaManagedAgentsWorkflowRunStatusEndedEvent object`

    A workflow run ended. Emitted once per run, as the last of the run's `workflow_run.*` events.

    - `type: "workflow_run.status_ended"`

    - `id: string`

      Unique identifier for this event.

    - `processed_at: string`

      Timestamp when this event was processed.

      format: date-time

    - `result: BetaManagedAgentsWorkflowRunResult`

      How the run ended.

      - `BetaManagedAgentsWorkflowRunResultCompleted object`

        The run's plan, a program that the agent wrote, finished. This does not say whether the work succeeded.

        - `type: "completed"`

      - `BetaManagedAgentsWorkflowRunResultErrorObject object`

        The run failed or reached its time limit.

        - `type: "error"`

        - `error: BetaManagedAgentsWorkflowRunErrorObject`

          Why the run did not finish.

          - `BetaManagedAgentsTimeoutWorkflowRunErrorObject object`

            The run reached its time limit.

            - `type: "timeout_error"`

            - `message: string`

              Short explanation written by the server. It never contains content from the run or its agents.

          - `BetaManagedAgentsProgramWorkflowRunErrorObject object`

            The plan, a program that the agent wrote, failed, or the server refused it.

            - `type: "program_error"`

            - `message: string`

              Short explanation written by the server. It never contains content from the run or its agents.

          - `BetaManagedAgentsUnknownWorkflowRunErrorObject object`

            A failure that has no type of its own.

            - `type: "unknown_error"`

            - `message: string`

              Short explanation written by the server. It never contains content from the run or its agents.

          - `BetaManagedAgentsThreadLimitWorkflowRunErrorObject object`

            The run exceeded the limit on the number of threads that a run can create.

            - `type: "thread_limit_error"`

            - `message: string`

              Short explanation written by the server. It never contains content from the run or its agents.

          - `BetaManagedAgentsMaxWorkflowRunsWorkflowRunErrorObject object`

            No run was created, because the session was at its limit of open workflow runs, which are runs that have not ended. Only `workflow_run.error` carries this type.

            - `type: "max_workflow_runs_error"`

            - `message: string`

              Short explanation written by the server. It never contains content from the run or its agents.

      - `BetaManagedAgentsWorkflowRunResultStopped object`

        The agent stopped the run.

        - `type: "stopped"`

    - `workflow_run_id: string`

      Identifier of the run. The same value is on all of the run's `workflow_run.*` events.

  - `BetaManagedAgentsWorkflowRunPhaseStartedEvent object`

    A workflow run's plan entered a phase.

    - `type: "workflow_run.phase_started"`

    - `id: string`

      Unique identifier for this event.

    - `processed_at: string`

      Timestamp when this event was processed.

      format: date-time

    - `workflow_run_id: string`

      Identifier of the run. The same value is on all of the run's `workflow_run.*` events.

    - `workflow_run_phase_id: string`

      Identifier of the phase, as in `phases` on the run's `workflow_run.created` event.

  - `BetaManagedAgentsWorkflowRunPhaseEndedEvent object`

    A workflow run's plan left a phase, or the run's end closed it. Emitted once for every `workflow_run.phase_started` event, before the run's `workflow_run.status_ended` event. The event does not say whether the plan finished the phase's work, or why it left.

    - `type: "workflow_run.phase_ended"`

    - `id: string`

      Unique identifier for this event.

    - `phase_started_id: string`

      Identifier of the `workflow_run.phase_started` event that opened the phase.

    - `processed_at: string`

      Timestamp when this event was processed.

      format: date-time

    - `workflow_run_id: string`

      Identifier of the run. The same value is on all of the run's `workflow_run.*` events.

    - `workflow_run_phase_id: string`

      Identifier of the phase, as in `phases` on the run's `workflow_run.created` event.

  - `BetaManagedAgentsWorkflowRunStatusRunningEvent object`

    A workflow run is running. Emitted when the run starts to execute, and each time it resumes after being idle. A run that starts idle emits `workflow_run.status_idle` first.

    - `type: "workflow_run.status_running"`

    - `id: string`

      Unique identifier for this event.

    - `processed_at: string`

      Timestamp when this event was processed.

      format: date-time

    - `workflow_run_id: string`

      Identifier of the run. The same value is on all of the run's `workflow_run.*` events.

  - `BetaManagedAgentsWorkflowRunStatusIdleEvent object`

    A workflow run is idle. Emitted each time the run goes idle, whatever the cause. If the run ends while idle, no `workflow_run.status_running` comes between this event and its `workflow_run.status_ended`.

    - `type: "workflow_run.status_idle"`

    - `id: string`

      Unique identifier for this event.

    - `processed_at: string`

      Timestamp when this event was processed.

      format: date-time

    - `workflow_run_id: string`

      Identifier of the run. The same value is on all of the run's `workflow_run.*` events.

  - `BetaManagedAgentsWorkflowRunErrorEvent object`

    A workflow run met an error, or an error kept a run from being created. A run that ends with a `result.type` of `error` emits this event before its `workflow_run.status_ended`, with the same `error`.

    - `type: "workflow_run.error"`

    - `id: string`

      Unique identifier for this event.

    - `error: BetaManagedAgentsWorkflowRunErrorObject`

      Why the run did not finish, or was not created.

    - `processed_at: string`

      Timestamp when this event was processed.

      format: date-time

    - `workflow_run_id: string or null`

      Identifier of the run that met the error, or `null` when the error kept a run from being created.

- `next_page: optional string or null`

  Opaque cursor for the next page. Null when no more results.

### Example

```bash
curl https://api.anthropic.com/v1/sessions/$SESSION_ID/events \
    -H 'anthropic-version: 2026-10-21' \
    -H 'anthropic-beta: managed-agents-2026-04-01' \
    -H "Authorization: Bearer $ANTHROPIC_API_KEY"
```

#### Response (200)

```json
{
  "data": [
    {
      "id": "sevt_011CZkZGPp1iBcp4kaQSihUm",
      "content": [
        {
          "text": "Where is my order #1234?",
          "type": "text"
        }
      ],
      "type": "user.message",
      "processed_at": "2026-03-15T10:00:00Z"
    },
    {
      "id": "sevt_011CZkZHPq1jCdq5mbRTjiVn",
      "content": [
        {
          "text": "Let me look up order #1234 for you.",
          "type": "text"
        }
      ],
      "processed_at": "2026-03-15T10:00:00Z",
      "type": "agent.message"
    }
  ],
  "next_page": "page_MjAyNS0wNS0xNFQwMDowMDowMFo="
}
```

### Example (Claude Platform on AWS)

```bash
curl https://aws-external-anthropic.$AWS_REGION.api.aws/v1/sessions/$SESSION_ID/events \
    -H 'anthropic-version: 2026-10-21' \
    -H 'anthropic-beta: managed-agents-2026-04-01' \
    --aws-sigv4 "aws:amz:$AWS_REGION:aws-external-anthropic" \
    --user "$AWS_ACCESS_KEY_ID:$AWS_SECRET_ACCESS_KEY" \
    -H "x-amz-security-token: $AWS_SESSION_TOKEN" \
    -H "anthropic-workspace-id: $ANTHROPIC_AWS_WORKSPACE_ID"
```

### Example (Google Cloud, Anthropic managed)

```bash
curl https://claude.googleapis.com/v1/projects/$ANTHROPIC_GOOGLE_CLOUD_PROJECT/locations/global/workspaces/$ANTHROPIC_GOOGLE_CLOUD_WORKSPACE_ID/invoke/v1/sessions/$SESSION_ID/events \
    -H 'anthropic-version: 2026-10-21' \
    -H 'anthropic-beta: managed-agents-2026-04-01' \
    -H "Authorization: Bearer $(gcloud auth application-default print-access-token)"
```

## Send Events

**POST** `/v1/sessions/{session_id}/events`

Send Events

### Path parameters

- `session_id: string`

### Headers

- `"anthropic-version": optional string`

  The version of the Claude API you want to use.

  Read more about versioning and our version history [here](https://platform.claude.com/docs/en/api/versioning?sdk=http).

- `"anthropic-beta": optional array of AnthropicBeta`

  This endpoint is in beta: requests must send `managed-agents-2026-04-01` in this header.

  - `string`

  - `"computer-use-2024-10-22"`

  - `"computer-use-2025-01-24"`

  - `"output-128k-2025-02-19"`

  - `"mcp-client-2025-04-04"`

  - `"mcp-client-2025-11-20"`

  - `"dev-full-thinking-2025-05-14"`

  - `"interleaved-thinking-2025-05-14"`

  - `"code-execution-2025-05-22"`

  - `"context-1m-2025-08-07"`

  - `"context-management-2025-06-27"`

  - `"model-context-window-exceeded-2025-08-26"`

  - `"fast-mode-2026-02-01"`

  - `"output-300k-2026-03-24"`

  - `"user-profiles-2026-03-24"`

  - `"user-profiles-2026-08-18"`

  - `"user-profiles-2026-09-04"`

  - `"advisor-tool-2026-03-01"`

  - `"managed-agents-2026-04-01"`

  - `"dreaming-2026-04-21"`

  - `"thinking-token-count-2026-05-13"`

  - `"server-side-fallback-2026-06-01"`

  - `"server-side-fallback-2026-07-01"`

  - `"fallback-credit-2026-06-01"`

  - `"fallback-credit-2026-07-01"`

  - `"agent-memory-2026-07-22"`

  - `"mid-conversation-tool-changes-2026-07-01"`

  - `"compact-2026-01-12"`

  - `"computer-use-2025-11-24"`

  - `"mcp-tunnels-2026-06-22"`

  - `"structured-outputs-2025-11-13"`

  - `"task-budgets-2026-03-13"`

  - `"thinking-display-updates-2026-08-18"`

  - `"mid-conversation-output-config-2026-07-01"`

  - `"thinking-binding-controls-2026-08-01"`

  - `"mid-conversation-system-clear-at-2026-08-21"`

  - `"compact-2026-09-04"`

  - `"inline-tools-2026-09-15"`

  - `"mcp-client-2026-09-15"`

  - `"ce-plugins-2026-09-01"`

  - `"spend-limit-reads-2026-09-26"`

  - `"telemetry-destinations-2026-08-11"`

  - `"webhooks-2026-10-07"`

  - `"admin-user-sign-out-2026-10-08"`

  - `"message-threads-2026-08-12"`

  - `"analytics-usage-cost-2026-08-24"`

  - `"experimental-claude-tag-2026-10-21"`

  - `"admin-ip-allowlist-2026-10-22"`

  - `"ce-claude-code-managed-settings-2026-10-06"`

  - `"ce-connectors-2026-09-16"`

  - `"ce-project-tags-2026-10-09"`

  - `"efs-2026-10-01"`

  - `"google-managed-data-controls-2026-09-01"`

  - `"mcp-client-2026-11-21"`

  - `"platform-efs-attestation-2026-11-05"`

  - `"resumption-2026-10-08"`

  - `"thinking-display-titles-2026-12-01"`

  - `"user-profiles-billing-2026-10-01"`

- `"anthropic-workspace-id": optional string`

  Optional header to select the Workspace for this request. The value is a Workspace ID (for example, `wrkspc_011CZkZaBF1tNoB5wlCeusgy`).

  Only needed for credentials that can act on more than one Workspace. A credential that belongs to a specific Workspace may omit it; if sent, it must match that Workspace.

### Body parameters

- `events: array of BetaManagedAgentsEventParams`

  Events to send to the `session`.

  - `BetaManagedAgentsUserMessageEventParams object`

    Parameters for sending a user message to the session.

    - `type: "user.message"`

    - `content: array of BetaManagedAgentsTextBlock or BetaManagedAgentsImageBlock or BetaManagedAgentsDocumentBlock or BetaManagedAgentsRedactedBlock`

      Array of content blocks for the user message.

      - `BetaManagedAgentsTextBlock object`

        Regular text content.

        - `type: "text"`

        - `text: string`

          The text content.

          minLength: 1

      - `BetaManagedAgentsImageBlock object`

        Image content specified directly as base64 data or as a reference via a URL.

        - `type: "image"`

        - `source: BetaManagedAgentsBase64ImageSource or BetaManagedAgentsURLImageSource or BetaManagedAgentsFileImageSource`

          The source of the image data.

          - `BetaManagedAgentsBase64ImageSource object`

            Base64-encoded image data.

            - `type: "base64"`

            - `data: string`

              Base64-encoded image data.

              minLength: 1

            - `media_type: string`

              MIME type of the image (e.g., "image/png", "image/jpeg", "image/gif", "image/webp").

              minLength: 1

          - `BetaManagedAgentsURLImageSource object`

            Image referenced by URL.

            - `type: "url"`

            - `url: string`

              URL of the image to fetch.

              minLength: 1

          - `BetaManagedAgentsFileImageSource object`

            Image referenced by file ID.

            - `type: "file"`

            - `file_id: string`

              ID of a previously uploaded file.

              minLength: 1

      - `BetaManagedAgentsDocumentBlock object`

        Document content, either specified directly as base64 data, as text, or as a reference via a URL.

        - `type: "document"`

        - `source: BetaManagedAgentsBase64DocumentSource or BetaManagedAgentsPlainTextDocumentSource or BetaManagedAgentsURLDocumentSource or BetaManagedAgentsFileDocumentSource`

          The source of the document data.

          - `BetaManagedAgentsBase64DocumentSource object`

            Base64-encoded document data.

            - `type: "base64"`

            - `data: string`

              Base64-encoded document data.

              minLength: 1

            - `media_type: string`

              MIME type of the document (e.g., "application/pdf").

              minLength: 1

          - `BetaManagedAgentsPlainTextDocumentSource object`

            Plain text document content.

            - `type: "text"`

            - `data: string`

              The plain text content.

              minLength: 1

            - `media_type: "text/plain"`

              MIME type of the text content. Must be "text/plain".

          - `BetaManagedAgentsURLDocumentSource object`

            Document referenced by URL.

            - `type: "url"`

            - `url: string`

              URL of the document to fetch.

              minLength: 1

          - `BetaManagedAgentsFileDocumentSource object`

            Document referenced by file ID.

            - `type: "file"`

            - `file_id: string`

              ID of a previously uploaded file.

              minLength: 1

        - `context: optional string or null`

          Additional context about the document for the model.

        - `title: optional string or null`

          The title of the document.

      - `BetaManagedAgentsRedactedBlock object`

        Placeholder for content withheld by Anthropic model policy.

        - `type: "redacted"`

  - `BetaManagedAgentsUserInterruptEventParams object`

    Parameters for sending an interrupt to pause the agent.

    - `type: "user.interrupt"`

    - `session_thread_id: optional string or null`

      If absent, interrupts every non-archived thread in a multiagent session (or the primary alone in a single-agent session). If present, interrupts only the named thread.

  - `BetaManagedAgentsUserToolConfirmationEventParams object`

    Parameters for confirming or denying a tool execution request.

    - `type: "user.tool_confirmation"`

    - `result: "allow" or "deny"`

      The confirmation result: 'allow' or 'deny'.

      - `"allow"`

      - `"deny"`

    - `tool_use_id: string`

      The id of the `agent.tool_use`, `agent.mcp_tool_use` or `agent.custom_tool_use` event this confirmation answers. That event has `evaluated_permission` `ask`. Answer as soon as it arrives. A `session.status_idle` [event's](https://platform.claude.com/docs/en/api/beta/sessions/events/list?sdk=http#beta_managed_agents_session_requires_action.event_ids) `stop_reason.event_ids` field can also list the id, but that event can come much later, or never.

      minLength: 1, maxLength: 128

    - `deny_message: optional string or null`

      Optional message providing context for a 'deny' decision. Only allowed when result is 'deny'.

      maxLength: 10000

  - `BetaManagedAgentsUserCustomToolResultEventParams object`

    Parameters for providing the result of a custom tool execution.

    - `type: "user.custom_tool_result"`

    - `custom_tool_use_id: string`

      The id of the `agent.custom_tool_use` event this result corresponds to. A `session.status_idle` [event's](https://platform.claude.com/docs/en/api/beta/sessions/events/list?sdk=http#beta_managed_agents_session_requires_action.event_ids) `stop_reason.event_ids` field can also list the id, but that event can come much later, or never.

      minLength: 1, maxLength: 128

    - `content: optional array of BetaManagedAgentsTextBlock or BetaManagedAgentsImageBlock or BetaManagedAgentsDocumentBlock or BetaManagedAgentsSearchResultBlock`

      The result content returned by the tool.

      - `BetaManagedAgentsTextBlock object`

        Regular text content.

      - `BetaManagedAgentsImageBlock object`

        Image content specified directly as base64 data or as a reference via a URL.

      - `BetaManagedAgentsDocumentBlock object`

        Document content, either specified directly as base64 data, as text, or as a reference via a URL.

      - `BetaManagedAgentsSearchResultBlock object`

        A block containing a web search result.

        - `type: "search_result"`

        - `citations: BetaManagedAgentsSearchResultCitations`

          Citation settings for this search result.

          - `enabled: boolean`

            Whether citations are enabled for this search result.

        - `content: array of BetaManagedAgentsSearchResultContent`

          Array of text content blocks from the search result.

          - `type: "text"`

          - `text: string`

            The text content.

            minLength: 1

        - `source: string`

          The URL source of the search result.

          minLength: 1

        - `title: string`

          The title of the search result.

          minLength: 1

    - `is_error: optional boolean or null`

      Whether the tool execution resulted in an error.

  - `BetaManagedAgentsUserDefineOutcomeEventParams object`

    Parameters for defining an outcome the agent should work toward. The agent begins work on receipt.

    - `type: "user.define_outcome"`

    - `description: string`

      What the agent should produce. This is the task specification.

    - `rubric: BetaManagedAgentsFileRubricParams or BetaManagedAgentsTextRubricParams`

      How to grade the outcome. Text or file reference.

      - `BetaManagedAgentsFileRubricParams object`

        Rubric referenced by a file uploaded via the Files API.

        - `type: "file"`

        - `file_id: string`

          ID of the rubric file.

      - `BetaManagedAgentsTextRubricParams object`

        Rubric content provided inline as text.

        - `type: "text"`

        - `content: string`

          Rubric content. Plain text or markdown — the grader treats it as freeform text. Maximum 262144 characters.

          maxLength: 262144

    - `max_iterations: optional number or null`

      Eval→revision cycles before giving up. Default 3, max 20.

      format: int32

  - `BetaManagedAgentsUserToolResultEventParams object`

    Parameters for providing the result of an agent-toolset tool execution. Only valid on `self_hosted` environments, where sandbox-routed tools are executed by the client rather than the server.

    - `type: "user.tool_result"`

    - `tool_use_id: string`

      The id of the `agent.tool_use` event this result corresponds to, which can be found in the last `session.status_idle` [event's](https://platform.claude.com/docs/en/api/beta/sessions/events/list?sdk=http#beta_managed_agents_session_requires_action.event_ids) `stop_reason.event_ids` field. If the session has `async_tools` enabled, the session may never enter the idle state, so watch for `agent.tool_use` events and not session status. Run a call only if its `evaluated_permission` is `allow`, or after a `user.tool_confirmation` allows it.

      minLength: 1, maxLength: 128

    - `content: optional array of BetaManagedAgentsTextBlock or BetaManagedAgentsImageBlock or BetaManagedAgentsDocumentBlock or BetaManagedAgentsSearchResultBlock`

      The result content returned by the tool.

      - `BetaManagedAgentsTextBlock object`

        Regular text content.

      - `BetaManagedAgentsImageBlock object`

        Image content specified directly as base64 data or as a reference via a URL.

      - `BetaManagedAgentsDocumentBlock object`

        Document content, either specified directly as base64 data, as text, or as a reference via a URL.

      - `BetaManagedAgentsSearchResultBlock object`

        A block containing a web search result.

    - `is_error: optional boolean or null`

      Whether the tool execution resulted in an error.

  - `BetaManagedAgentsSystemMessageEventParams object`

    Privileged context for the accompanying turn and all subsequent turns, appended to the session's system context as a `role: "system"` turn rather than replacing the top-level system prompt. At most one per request: it must be the final event and immediately follow the `user.message`, `user.tool_result`, or `user.custom_tool_result` it accompanies. Only supported on models that accept mid-conversation system messages.

    - `type: "system.message"`

    - `content: array of BetaManagedAgentsSystemContentBlock`

      System content blocks to append. Text-only.

      - `type: "text"`

      - `text: string`

        The text content.

        minLength: 1

### Returns

- `BetaManagedAgentsSendSessionEvents object`

  Events that were successfully sent to the session.

  - `data: optional array of BetaManagedAgentsUserMessageEvent or BetaManagedAgentsUserInterruptEvent or BetaManagedAgentsUserToolConfirmationEvent or 4 more`

    Sent events

    - `BetaManagedAgentsUserMessageEvent object`

      A user message event in the session conversation.

      - `type: "user.message"`

      - `id: string`

        Unique identifier for this event.

      - `content: array of BetaManagedAgentsTextBlock or BetaManagedAgentsImageBlock or BetaManagedAgentsDocumentBlock or BetaManagedAgentsRedactedBlock`

        Array of content blocks comprising the user message.

        - `BetaManagedAgentsTextBlock object`

          Regular text content.

          - `type: "text"`

          - `text: string`

            The text content.

            minLength: 1

        - `BetaManagedAgentsImageBlock object`

          Image content specified directly as base64 data or as a reference via a URL.

          - `type: "image"`

          - `source: BetaManagedAgentsBase64ImageSource or BetaManagedAgentsURLImageSource or BetaManagedAgentsFileImageSource`

            The source of the image data.

            - `BetaManagedAgentsBase64ImageSource object`

              Base64-encoded image data.

              - `type: "base64"`

              - `data: string`

                Base64-encoded image data.

                minLength: 1

              - `media_type: string`

                MIME type of the image (e.g., "image/png", "image/jpeg", "image/gif", "image/webp").

                minLength: 1

            - `BetaManagedAgentsURLImageSource object`

              Image referenced by URL.

              - `type: "url"`

              - `url: string`

                URL of the image to fetch.

                minLength: 1

            - `BetaManagedAgentsFileImageSource object`

              Image referenced by file ID.

              - `type: "file"`

              - `file_id: string`

                ID of a previously uploaded file.

                minLength: 1

        - `BetaManagedAgentsDocumentBlock object`

          Document content, either specified directly as base64 data, as text, or as a reference via a URL.

          - `type: "document"`

          - `source: BetaManagedAgentsBase64DocumentSource or BetaManagedAgentsPlainTextDocumentSource or BetaManagedAgentsURLDocumentSource or BetaManagedAgentsFileDocumentSource`

            The source of the document data.

            - `BetaManagedAgentsBase64DocumentSource object`

              Base64-encoded document data.

              - `type: "base64"`

              - `data: string`

                Base64-encoded document data.

                minLength: 1

              - `media_type: string`

                MIME type of the document (e.g., "application/pdf").

                minLength: 1

            - `BetaManagedAgentsPlainTextDocumentSource object`

              Plain text document content.

              - `type: "text"`

              - `data: string`

                The plain text content.

                minLength: 1

              - `media_type: "text/plain"`

                MIME type of the text content. Must be "text/plain".

            - `BetaManagedAgentsURLDocumentSource object`

              Document referenced by URL.

              - `type: "url"`

              - `url: string`

                URL of the document to fetch.

                minLength: 1

            - `BetaManagedAgentsFileDocumentSource object`

              Document referenced by file ID.

              - `type: "file"`

              - `file_id: string`

                ID of a previously uploaded file.

                minLength: 1

          - `context: optional string or null`

            Additional context about the document for the model.

          - `title: optional string or null`

            The title of the document.

        - `BetaManagedAgentsRedactedBlock object`

          Placeholder for content withheld by Anthropic model policy.

          - `type: "redacted"`

      - `processed_at: optional string or null`

        Timestamp when the agent finished processing this message.

        format: date-time

    - `BetaManagedAgentsUserInterruptEvent object`

      An interrupt event that pauses agent execution and returns control to the user.

      - `type: "user.interrupt"`

      - `id: string`

        Unique identifier for this event.

      - `processed_at: optional string or null`

        Timestamp when the interrupt was processed.

        format: date-time

      - `session_thread_id: optional string or null`

        If absent, interrupts every non-archived thread in a multiagent session (or the primary alone in a single-agent session). If present, interrupts only the named thread.

    - `BetaManagedAgentsUserToolConfirmationEvent object`

      A tool confirmation event that approves or denies a pending tool execution.

      - `type: "user.tool_confirmation"`

      - `id: string`

        Unique identifier for this event.

      - `result: "allow" or "deny"`

        The confirmation result: 'allow' or 'deny'.

        - `"allow"`

        - `"deny"`

      - `tool_use_id: string`

        The id of the `agent.tool_use`, `agent.mcp_tool_use` or `agent.custom_tool_use` event this confirmation answers. That event has `evaluated_permission` `ask`. A `session.status_idle` [event's](https://platform.claude.com/docs/en/api/beta/sessions/events/list?sdk=http#beta_managed_agents_session_requires_action.event_ids) `stop_reason.event_ids` field can also list the id, but that event can come much later, or never.

      - `deny_message: optional string or null`

        Optional message providing context for a 'deny' decision. Only allowed when result is 'deny'.

        maxLength: 10000

      - `processed_at: optional string or null`

        Timestamp when the confirmation was processed.

        format: date-time

      - `session_thread_id: optional string or null`

        Set by the server to the subagent thread this confirmation was routed to. Omitted when it was routed to the primary thread.

    - `BetaManagedAgentsUserCustomToolResultEvent object`

      Event sent by the client providing the result of a custom tool execution.

      - `type: "user.custom_tool_result"`

      - `id: string`

        Unique identifier for this event.

      - `custom_tool_use_id: string`

        The id of the `agent.custom_tool_use` event this result corresponds to. A `session.status_idle` [event's](https://platform.claude.com/docs/en/api/beta/sessions/events/list?sdk=http#beta_managed_agents_session_requires_action.event_ids) `stop_reason.event_ids` field can also list the id, but that event can come much later, or never.

      - `content: optional array of BetaManagedAgentsTextBlock or BetaManagedAgentsImageBlock or BetaManagedAgentsDocumentBlock or BetaManagedAgentsSearchResultBlock`

        The result content returned by the tool.

        - `BetaManagedAgentsTextBlock object`

          Regular text content.

        - `BetaManagedAgentsImageBlock object`

          Image content specified directly as base64 data or as a reference via a URL.

        - `BetaManagedAgentsDocumentBlock object`

          Document content, either specified directly as base64 data, as text, or as a reference via a URL.

        - `BetaManagedAgentsSearchResultBlock object`

          A block containing a web search result.

          - `type: "search_result"`

          - `citations: BetaManagedAgentsSearchResultCitations`

            Citation settings for this search result.

            - `enabled: boolean`

              Whether citations are enabled for this search result.

          - `content: array of BetaManagedAgentsSearchResultContent`

            Array of text content blocks from the search result.

            - `type: "text"`

            - `text: string`

              The text content.

              minLength: 1

          - `source: string`

            The URL source of the search result.

            minLength: 1

          - `title: string`

            The title of the search result.

            minLength: 1

      - `is_error: optional boolean or null`

        Whether the tool execution resulted in an error.

      - `processed_at: optional string or null`

        Timestamp when this result was processed.

        format: date-time

      - `session_thread_id: optional string or null`

        Set by the server to the subagent thread this result was routed to. Omitted when it was routed to the primary thread.

    - `BetaManagedAgentsUserDefineOutcomeEvent object`

      Echo of a `user.define_outcome` input event. Carries the server-generated `outcome_id` that subsequent `span.outcome_evaluation_*` events reference.

      - `type: "user.define_outcome"`

      - `id: string`

        Unique identifier for this event.

      - `description: string`

        What the agent should produce. Copied from the input event.

      - `max_iterations: number or null`

        Evaluate-then-revise cycles before giving up. Default 3, max 20.

        format: int32

      - `outcome_id: string`

        Server-generated `outc_` ID for this outcome. Referenced by `span.outcome_evaluation_*` events and the session's `outcome_evaluations` list.

      - `processed_at: string`

        Timestamp when the outcome was accepted.

        format: date-time

      - `rubric: BetaManagedAgentsFileRubric or BetaManagedAgentsTextRubric`

        How to grade the outcome. File rubrics are currently resolved to their text content; clients should handle both variants.

        - `BetaManagedAgentsFileRubric object`

          Rubric referenced by a file uploaded via the Files API.

          - `type: "file"`

          - `file_id: string`

            ID of the rubric file.

        - `BetaManagedAgentsTextRubric object`

          Rubric content provided inline as text.

          - `type: "text"`

          - `content: string`

            Rubric content. Plain text or markdown — the grader treats it as freeform text.

    - `BetaManagedAgentsUserToolResultEvent object`

      Event sent by the client providing the result of an agent-toolset tool execution. Only valid on `self_hosted` environments, where sandbox-routed tools are executed by the client rather than the server.

      - `type: "user.tool_result"`

      - `id: string`

        Unique identifier for this event.

      - `tool_use_id: string`

        The id of the `agent.tool_use` event this result corresponds to, which can be found in the last `session.status_idle` [event's](https://platform.claude.com/docs/en/api/beta/sessions/events/list?sdk=http#beta_managed_agents_session_requires_action.event_ids) `stop_reason.event_ids` field. If the session has `async_tools` enabled, the session may never enter the idle state, so watch for `agent.tool_use` events and not session status. Run a call only if its `evaluated_permission` is `allow`, or after a `user.tool_confirmation` allows it.

      - `content: optional array of BetaManagedAgentsTextBlock or BetaManagedAgentsImageBlock or BetaManagedAgentsDocumentBlock or BetaManagedAgentsSearchResultBlock`

        The result content returned by the tool.

        - `BetaManagedAgentsTextBlock object`

          Regular text content.

        - `BetaManagedAgentsImageBlock object`

          Image content specified directly as base64 data or as a reference via a URL.

        - `BetaManagedAgentsDocumentBlock object`

          Document content, either specified directly as base64 data, as text, or as a reference via a URL.

        - `BetaManagedAgentsSearchResultBlock object`

          A block containing a web search result.

      - `is_error: optional boolean or null`

        Whether the tool execution resulted in an error.

      - `processed_at: optional string or null`

        Timestamp when this result was processed.

        format: date-time

      - `session_thread_id: optional string or null`

        Set by the server to the subagent thread this result was routed to. Omitted when it was routed to the primary thread.

    - `BetaManagedAgentsSystemMessageEvent object`

      A mid-conversation system message event. Carries system-role content that is appended to the session as a `role: "system"` turn.

      - `type: "system.message"`

      - `id: string`

        Unique identifier for this event.

      - `content: array of BetaManagedAgentsSystemContentBlock`

        System content blocks. Text-only.

        - `type: "text"`

        - `text: string`

          The text content.

          minLength: 1

      - `processed_at: optional string or null`

        Timestamp when this system message was processed.

        format: date-time

### Example

```bash
curl https://api.anthropic.com/v1/sessions/$SESSION_ID/events \
    -H 'Content-Type: application/json' \
    -H 'anthropic-version: 2026-10-21' \
    -H 'anthropic-beta: managed-agents-2026-04-01' \
    -H "Authorization: Bearer $ANTHROPIC_API_KEY" \
    -d '{
          "events": [
            {
              "content": [
                {
                  "text": "Where is my order #1234?",
                  "type": "text"
                }
              ],
              "type": "user.message"
            }
          ]
        }'
```

#### Response (200)

```json
{
  "data": [
    {
      "id": "sevt_011CZkZGPp1iBcp4kaQSihUm",
      "content": [
        {
          "text": "Where is my order #1234?",
          "type": "text"
        }
      ],
      "type": "user.message",
      "processed_at": "2026-03-15T10:00:00Z"
    }
  ]
}
```

### Example (Claude Platform on AWS)

```bash
curl https://aws-external-anthropic.$AWS_REGION.api.aws/v1/sessions/$SESSION_ID/events \
    -H 'Content-Type: application/json' \
    -H 'anthropic-version: 2026-10-21' \
    -H 'anthropic-beta: managed-agents-2026-04-01' \
    --aws-sigv4 "aws:amz:$AWS_REGION:aws-external-anthropic" \
    --user "$AWS_ACCESS_KEY_ID:$AWS_SECRET_ACCESS_KEY" \
    -H "x-amz-security-token: $AWS_SESSION_TOKEN" \
    -H "anthropic-workspace-id: $ANTHROPIC_AWS_WORKSPACE_ID" \
    -d '{
          "events": [
            {
              "content": [
                {
                  "text": "Where is my order #1234?",
                  "type": "text"
                }
              ],
              "type": "user.message"
            }
          ]
        }'
```

### Example (Google Cloud, Anthropic managed)

```bash
curl https://claude.googleapis.com/v1/projects/$ANTHROPIC_GOOGLE_CLOUD_PROJECT/locations/global/workspaces/$ANTHROPIC_GOOGLE_CLOUD_WORKSPACE_ID/invoke/v1/sessions/$SESSION_ID/events \
    -H 'Content-Type: application/json' \
    -H 'anthropic-version: 2026-10-21' \
    -H 'anthropic-beta: managed-agents-2026-04-01' \
    -H "Authorization: Bearer $(gcloud auth application-default print-access-token)" \
    -d '{
          "events": [
            {
              "content": [
                {
                  "text": "Where is my order #1234?",
                  "type": "text"
                }
              ],
              "type": "user.message"
            }
          ]
        }'
```

## Stream Events

**GET** `/v1/sessions/{session_id}/events/stream`

Stream Events

### Path parameters

- `session_id: string`

### Query parameters

- `"event_deltas[]": optional array of BetaManagedAgentsDeltaType`

  When set, this connection also receives streaming deltas (`event_start`, `event_delta`) while an event is being produced, before the event itself arrives. Deltas are best-effort; when the final event is produced it carries the complete content. A model request that ends early (an error or interrupt) produces no final event — its terminal `span.model_request_end` closes the preview. Accepts one or more event types to preview and may be repeated: `agent.message` streams `content_delta` fragments; `agent.thinking` is start-only — a signal that the agent has begun extended thinking, concluded by the `agent.thinking` event itself. Only previews of the requested event types are sent.

  - `"agent.message"`

  - `"agent.thinking"`

### Headers

- `"anthropic-version": optional string`

  The version of the Claude API you want to use.

  Read more about versioning and our version history [here](https://platform.claude.com/docs/en/api/versioning?sdk=http).

- `"anthropic-beta": optional array of AnthropicBeta`

  This endpoint is in beta: requests must send `managed-agents-2026-04-01` in this header.

  - `string`

  - `"computer-use-2024-10-22"`

  - `"computer-use-2025-01-24"`

  - `"output-128k-2025-02-19"`

  - `"mcp-client-2025-04-04"`

  - `"mcp-client-2025-11-20"`

  - `"dev-full-thinking-2025-05-14"`

  - `"interleaved-thinking-2025-05-14"`

  - `"code-execution-2025-05-22"`

  - `"context-1m-2025-08-07"`

  - `"context-management-2025-06-27"`

  - `"model-context-window-exceeded-2025-08-26"`

  - `"fast-mode-2026-02-01"`

  - `"output-300k-2026-03-24"`

  - `"user-profiles-2026-03-24"`

  - `"user-profiles-2026-08-18"`

  - `"user-profiles-2026-09-04"`

  - `"advisor-tool-2026-03-01"`

  - `"managed-agents-2026-04-01"`

  - `"dreaming-2026-04-21"`

  - `"thinking-token-count-2026-05-13"`

  - `"server-side-fallback-2026-06-01"`

  - `"server-side-fallback-2026-07-01"`

  - `"fallback-credit-2026-06-01"`

  - `"fallback-credit-2026-07-01"`

  - `"agent-memory-2026-07-22"`

  - `"mid-conversation-tool-changes-2026-07-01"`

  - `"compact-2026-01-12"`

  - `"computer-use-2025-11-24"`

  - `"mcp-tunnels-2026-06-22"`

  - `"structured-outputs-2025-11-13"`

  - `"task-budgets-2026-03-13"`

  - `"thinking-display-updates-2026-08-18"`

  - `"mid-conversation-output-config-2026-07-01"`

  - `"thinking-binding-controls-2026-08-01"`

  - `"mid-conversation-system-clear-at-2026-08-21"`

  - `"compact-2026-09-04"`

  - `"inline-tools-2026-09-15"`

  - `"mcp-client-2026-09-15"`

  - `"ce-plugins-2026-09-01"`

  - `"spend-limit-reads-2026-09-26"`

  - `"telemetry-destinations-2026-08-11"`

  - `"webhooks-2026-10-07"`

  - `"admin-user-sign-out-2026-10-08"`

  - `"message-threads-2026-08-12"`

  - `"analytics-usage-cost-2026-08-24"`

  - `"experimental-claude-tag-2026-10-21"`

  - `"admin-ip-allowlist-2026-10-22"`

  - `"ce-claude-code-managed-settings-2026-10-06"`

  - `"ce-connectors-2026-09-16"`

  - `"ce-project-tags-2026-10-09"`

  - `"efs-2026-10-01"`

  - `"google-managed-data-controls-2026-09-01"`

  - `"mcp-client-2026-11-21"`

  - `"platform-efs-attestation-2026-11-05"`

  - `"resumption-2026-10-08"`

  - `"thinking-display-titles-2026-12-01"`

  - `"user-profiles-billing-2026-10-01"`

- `"anthropic-workspace-id": optional string`

  Optional header to select the Workspace for this request. The value is a Workspace ID (for example, `wrkspc_011CZkZaBF1tNoB5wlCeusgy`).

  Only needed for credentials that can act on more than one Workspace. A credential that belongs to a specific Workspace may omit it; if sent, it must match that Workspace.

### Returns

- `BetaManagedAgentsStreamSessionEvents = BetaManagedAgentsUserMessageEvent or BetaManagedAgentsUserInterruptEvent or BetaManagedAgentsUserToolConfirmationEvent or 41 more`

  Server-sent event in the session stream.

  - `BetaManagedAgentsUserMessageEvent object`

    A user message event in the session conversation.

    - `type: "user.message"`

    - `id: string`

      Unique identifier for this event.

    - `content: array of BetaManagedAgentsTextBlock or BetaManagedAgentsImageBlock or BetaManagedAgentsDocumentBlock or BetaManagedAgentsRedactedBlock`

      Array of content blocks comprising the user message.

      - `BetaManagedAgentsTextBlock object`

        Regular text content.

        - `type: "text"`

        - `text: string`

          The text content.

          minLength: 1

      - `BetaManagedAgentsImageBlock object`

        Image content specified directly as base64 data or as a reference via a URL.

        - `type: "image"`

        - `source: BetaManagedAgentsBase64ImageSource or BetaManagedAgentsURLImageSource or BetaManagedAgentsFileImageSource`

          The source of the image data.

          - `BetaManagedAgentsBase64ImageSource object`

            Base64-encoded image data.

            - `type: "base64"`

            - `data: string`

              Base64-encoded image data.

              minLength: 1

            - `media_type: string`

              MIME type of the image (e.g., "image/png", "image/jpeg", "image/gif", "image/webp").

              minLength: 1

          - `BetaManagedAgentsURLImageSource object`

            Image referenced by URL.

            - `type: "url"`

            - `url: string`

              URL of the image to fetch.

              minLength: 1

          - `BetaManagedAgentsFileImageSource object`

            Image referenced by file ID.

            - `type: "file"`

            - `file_id: string`

              ID of a previously uploaded file.

              minLength: 1

      - `BetaManagedAgentsDocumentBlock object`

        Document content, either specified directly as base64 data, as text, or as a reference via a URL.

        - `type: "document"`

        - `source: BetaManagedAgentsBase64DocumentSource or BetaManagedAgentsPlainTextDocumentSource or BetaManagedAgentsURLDocumentSource or BetaManagedAgentsFileDocumentSource`

          The source of the document data.

          - `BetaManagedAgentsBase64DocumentSource object`

            Base64-encoded document data.

            - `type: "base64"`

            - `data: string`

              Base64-encoded document data.

              minLength: 1

            - `media_type: string`

              MIME type of the document (e.g., "application/pdf").

              minLength: 1

          - `BetaManagedAgentsPlainTextDocumentSource object`

            Plain text document content.

            - `type: "text"`

            - `data: string`

              The plain text content.

              minLength: 1

            - `media_type: "text/plain"`

              MIME type of the text content. Must be "text/plain".

          - `BetaManagedAgentsURLDocumentSource object`

            Document referenced by URL.

            - `type: "url"`

            - `url: string`

              URL of the document to fetch.

              minLength: 1

          - `BetaManagedAgentsFileDocumentSource object`

            Document referenced by file ID.

            - `type: "file"`

            - `file_id: string`

              ID of a previously uploaded file.

              minLength: 1

        - `context: optional string or null`

          Additional context about the document for the model.

        - `title: optional string or null`

          The title of the document.

      - `BetaManagedAgentsRedactedBlock object`

        Placeholder for content withheld by Anthropic model policy.

        - `type: "redacted"`

    - `processed_at: optional string or null`

      Timestamp when the agent finished processing this message.

      format: date-time

  - `BetaManagedAgentsUserInterruptEvent object`

    An interrupt event that pauses agent execution and returns control to the user.

    - `type: "user.interrupt"`

    - `id: string`

      Unique identifier for this event.

    - `processed_at: optional string or null`

      Timestamp when the interrupt was processed.

      format: date-time

    - `session_thread_id: optional string or null`

      If absent, interrupts every non-archived thread in a multiagent session (or the primary alone in a single-agent session). If present, interrupts only the named thread.

  - `BetaManagedAgentsUserToolConfirmationEvent object`

    A tool confirmation event that approves or denies a pending tool execution.

    - `type: "user.tool_confirmation"`

    - `id: string`

      Unique identifier for this event.

    - `result: "allow" or "deny"`

      The confirmation result: 'allow' or 'deny'.

      - `"allow"`

      - `"deny"`

    - `tool_use_id: string`

      The id of the `agent.tool_use`, `agent.mcp_tool_use` or `agent.custom_tool_use` event this confirmation answers. That event has `evaluated_permission` `ask`. A `session.status_idle` [event's](https://platform.claude.com/docs/en/api/beta/sessions/events/list?sdk=http#beta_managed_agents_session_requires_action.event_ids) `stop_reason.event_ids` field can also list the id, but that event can come much later, or never.

    - `deny_message: optional string or null`

      Optional message providing context for a 'deny' decision. Only allowed when result is 'deny'.

      maxLength: 10000

    - `processed_at: optional string or null`

      Timestamp when the confirmation was processed.

      format: date-time

    - `session_thread_id: optional string or null`

      Set by the server to the subagent thread this confirmation was routed to. Omitted when it was routed to the primary thread.

  - `BetaManagedAgentsUserCustomToolResultEvent object`

    Event sent by the client providing the result of a custom tool execution.

    - `type: "user.custom_tool_result"`

    - `id: string`

      Unique identifier for this event.

    - `custom_tool_use_id: string`

      The id of the `agent.custom_tool_use` event this result corresponds to. A `session.status_idle` [event's](https://platform.claude.com/docs/en/api/beta/sessions/events/list?sdk=http#beta_managed_agents_session_requires_action.event_ids) `stop_reason.event_ids` field can also list the id, but that event can come much later, or never.

    - `content: optional array of BetaManagedAgentsTextBlock or BetaManagedAgentsImageBlock or BetaManagedAgentsDocumentBlock or BetaManagedAgentsSearchResultBlock`

      The result content returned by the tool.

      - `BetaManagedAgentsTextBlock object`

        Regular text content.

      - `BetaManagedAgentsImageBlock object`

        Image content specified directly as base64 data or as a reference via a URL.

      - `BetaManagedAgentsDocumentBlock object`

        Document content, either specified directly as base64 data, as text, or as a reference via a URL.

      - `BetaManagedAgentsSearchResultBlock object`

        A block containing a web search result.

        - `type: "search_result"`

        - `citations: BetaManagedAgentsSearchResultCitations`

          Citation settings for this search result.

          - `enabled: boolean`

            Whether citations are enabled for this search result.

        - `content: array of BetaManagedAgentsSearchResultContent`

          Array of text content blocks from the search result.

          - `type: "text"`

          - `text: string`

            The text content.

            minLength: 1

        - `source: string`

          The URL source of the search result.

          minLength: 1

        - `title: string`

          The title of the search result.

          minLength: 1

    - `is_error: optional boolean or null`

      Whether the tool execution resulted in an error.

    - `processed_at: optional string or null`

      Timestamp when this result was processed.

      format: date-time

    - `session_thread_id: optional string or null`

      Set by the server to the subagent thread this result was routed to. Omitted when it was routed to the primary thread.

  - `BetaManagedAgentsAgentCustomToolUseEvent object`

    Event emitted when the agent calls a custom tool. When `evaluated_permission` is present, act on it as soon as this event arrives, without waiting for `session.status_idle`: on `allow`, run the tool and send `user.custom_tool_result`; on `ask`, send `user.tool_confirmation`; on `deny`, do not run the tool. The session stays `running` while it has other work to do, so an idle event for this call can come much later, or never. When `evaluated_permission` is absent, no decision is shown and the server may have refused the call: run it only once a `session.status_idle` lists its id in `stop_reason.event_ids`, even if that takes a long time or never happens. In either case, the server can close a call before the client answers it, for example at an interrupt: a result for this event's id that the client did not send then appears on the thread that made the call. The call is then over: do not start the tool, stop it if it is running, and send nothing more for this id.

    - `type: "agent.custom_tool_use"`

    - `id: string`

      Unique identifier for this event.

    - `input: map[unknown]`

      Input parameters for the tool call.

    - `name: string`

      Name of the custom tool being called.

    - `processed_at: string`

      Timestamp when this tool use was processed.

      format: date-time

    - `evaluated_permission: optional BetaManagedAgentsAgentEvaluatedPermission`

      The server's permission decision for this call. allow: the call waits for the client to run the tool and send `user.custom_tool_result`. ask: the call waits for a `user.tool_confirmation` naming this event's id; if the client allows the call, it then runs the tool and sends `user.custom_tool_result` for the same id, and no new `agent.custom_tool_use` event comes for it. deny: the call is not for the client to run; the server closes it with an error result itself, and any result the client sends for this id has no effect. Can be absent, for example on events recorded before custom tools carried a permission policy. An absent value is not a decision, and the server may have refused the call: run such a call only once a `session.status_idle` lists its id in `stop_reason.event_ids`. If `evaluated_permission` is present, do not wait for an idle event.

      - `"allow"`

      - `"ask"`

      - `"deny"`

    - `evaluation: optional BetaManagedAgentsAgentToolEvaluation`

      Which resolved permission_policy produced evaluated_permission: always_allow, always_ask, or auto (with the server's per-invocation judgement). Absent when evaluated_permission is absent, and when the server refused the call before any policy applied (for example, the tool was removed from the session); such a refusal has evaluated_permission deny.

      - `BetaManagedAgentsAgentToolEvaluationAlwaysAllow object`

        The resolved permission_policy was always_allow; accompanies evaluated_permission "allow".

        - `type: "always_allow"`

      - `BetaManagedAgentsAgentToolEvaluationAlwaysAsk object`

        The resolved permission_policy was always_ask; accompanies evaluated_permission "ask".

        - `type: "always_ask"`

      - `BetaManagedAgentsAgentToolEvaluationAuto object`

        The resolved permission_policy was auto: the server judged this invocation individually.

        - `type: "auto"`

        - `evaluated_permission: BetaManagedAgentsAgentAutoEvaluatedPermission`

          The server's judgement for this invocation.

          - `BetaManagedAgentsAgentAutoEvaluatedPermissionAllow object`

            The server judged the invocation safe to execute without client approval.

            - `type: "allow"`

          - `BetaManagedAgentsAgentAutoEvaluatedPermissionAsk object`

            The server reached no judgement; the invocation is held for client approval.

            - `type: "ask"`

            - `reason_code: string`

              The judgement's grounds in registry-bound terms, for client branching and audit rather than end-user display. Open registry; currently "indeterminate" (no judgement was reached). Clients must tolerate values outside this set.

              maxLength: 64

          - `BetaManagedAgentsAgentAutoEvaluatedPermissionDeny object`

            The server judged the invocation high-risk, or reached no judgement and did not hold it for client approval (for example, because the organization is out of credits or has reached a spend limit): it is not executed, and an error tool result is appended in its place.

            - `type: "deny"`

            - `reason_code: string`

              The judgement's grounds in registry-bound terms. Open registry; currently "high_risk" (judged high-risk; the call does not run) and "indeterminate" (no judgement was reached; the call does not run). Clients must tolerate values outside this set.

              maxLength: 64

    - `session_thread_id: optional string or null`

      When set, this event was cross-posted from a subagent's thread to surface its custom tool use on the primary thread's stream. Empty on the thread's own events. Informational only: the server routes the matching `user.custom_tool_result` by `custom_tool_use_id`, so clients do not send it back.

  - `BetaManagedAgentsAgentMessageEvent object`

    An agent response event in the session conversation.

    - `type: "agent.message"`

    - `id: string`

      Unique identifier for this event.

    - `content: array of BetaManagedAgentsTextBlock or BetaManagedAgentsRedactedBlock`

      Array of text blocks comprising the agent response.

      - `BetaManagedAgentsTextBlock object`

        Regular text content.

      - `BetaManagedAgentsRedactedBlock object`

        Placeholder for content withheld by Anthropic model policy.

    - `processed_at: string`

      Timestamp when this response was generated.

      format: date-time

  - `BetaManagedAgentsAgentThinkingEvent object`

    Indicates the agent is making forward progress via extended thinking. A progress signal, not a content carrier.

    - `type: "agent.thinking"`

    - `id: string`

      Unique identifier for this event.

    - `processed_at: string`

      Timestamp when this thinking was produced.

      format: date-time

  - `BetaManagedAgentsAgentMCPToolUseEvent object`

    Event emitted when the agent invokes a tool provided by an MCP server.

    - `type: "agent.mcp_tool_use"`

    - `id: string`

      Unique identifier for this event.

    - `input: map[unknown]`

      Input parameters for the tool call.

    - `mcp_server_name: string`

      Name of the MCP server providing the tool.

    - `name: string`

      Name of the MCP tool being used.

    - `processed_at: string`

      Timestamp when this event was processed.

      format: date-time

    - `evaluated_permission: optional BetaManagedAgentsAgentEvaluatedPermission`

      The evaluated permission policy for this tool invocation.

    - `evaluation: optional BetaManagedAgentsAgentToolEvaluation`

      Which resolved permission_policy produced evaluated_permission: always_allow, always_ask, or auto (with the server's per-invocation judgement). Absent only when the server refused the call before any policy applied (for example, the named tool is not enabled in the session); such a refusal has evaluated_permission deny. An event recorded before this field existed reads as the arm its evaluated_permission implies (always_allow for allow, always_ask for ask).

    - `session_thread_id: optional string or null`

      When set, this event was cross-posted from a subagent's thread to surface its permission request on the primary thread's stream. Empty on the thread's own events. Informational only: the server routes the matching `user.tool_confirmation` by `tool_use_id`, so clients do not send it back.

  - `BetaManagedAgentsAgentMCPToolResultEvent object`

    Event representing the result of an MCP tool execution.

    - `type: "agent.mcp_tool_result"`

    - `id: string`

      Unique identifier for this event.

    - `mcp_tool_use_id: string`

      The id of the `agent.mcp_tool_use` event this result corresponds to.

    - `processed_at: string`

      Timestamp when this event was processed.

      format: date-time

    - `content: optional array of BetaManagedAgentsTextBlock or BetaManagedAgentsImageBlock or BetaManagedAgentsDocumentBlock or BetaManagedAgentsSearchResultBlock`

      The result content returned by the tool.

      - `BetaManagedAgentsTextBlock object`

        Regular text content.

      - `BetaManagedAgentsImageBlock object`

        Image content specified directly as base64 data or as a reference via a URL.

      - `BetaManagedAgentsDocumentBlock object`

        Document content, either specified directly as base64 data, as text, or as a reference via a URL.

      - `BetaManagedAgentsSearchResultBlock object`

        A block containing a web search result.

    - `is_error: optional boolean or null`

      Whether the tool execution resulted in an error.

  - `BetaManagedAgentsAgentToolUseEvent object`

    Event emitted when the agent invokes a built-in agent tool.

    - `type: "agent.tool_use"`

    - `id: string`

      Unique identifier for this event.

    - `input: map[unknown]`

      Input parameters for the tool call.

    - `name: string`

      Name of the agent tool being used.

    - `processed_at: string`

      Timestamp when this event was processed.

      format: date-time

    - `evaluated_permission: optional BetaManagedAgentsAgentEvaluatedPermission`

      The evaluated permission policy for this tool invocation.

    - `evaluation: optional BetaManagedAgentsAgentToolEvaluation`

      Which resolved permission_policy produced evaluated_permission: always_allow, always_ask, or auto (with the server's per-invocation judgement). Absent only when the server refused the call before any policy applied (for example, the named tool is not enabled in the session); such a refusal has evaluated_permission deny. An event recorded before this field existed reads as the arm its evaluated_permission implies (always_allow for allow, always_ask for ask).

    - `session_thread_id: optional string or null`

      When set, this event was cross-posted from a subagent's thread to surface its permission request on the primary thread's stream. Empty on the thread's own events. Informational only: the server routes the matching `user.tool_confirmation` or `user.tool_result` by `tool_use_id`, so clients do not send it back.

  - `BetaManagedAgentsAgentToolResultEvent object`

    Event representing the result of an agent tool execution.

    - `type: "agent.tool_result"`

    - `id: string`

      Unique identifier for this event.

    - `processed_at: string`

      Timestamp when this event was processed.

      format: date-time

    - `tool_use_id: string`

      The id of the `agent.tool_use` event this result corresponds to.

    - `content: optional array of BetaManagedAgentsTextBlock or BetaManagedAgentsImageBlock or BetaManagedAgentsDocumentBlock or BetaManagedAgentsSearchResultBlock`

      The result content returned by the tool.

      - `BetaManagedAgentsTextBlock object`

        Regular text content.

      - `BetaManagedAgentsImageBlock object`

        Image content specified directly as base64 data or as a reference via a URL.

      - `BetaManagedAgentsDocumentBlock object`

        Document content, either specified directly as base64 data, as text, or as a reference via a URL.

      - `BetaManagedAgentsSearchResultBlock object`

        A block containing a web search result.

    - `is_error: optional boolean or null`

      Whether the tool execution resulted in an error.

  - `BetaManagedAgentsAgentThreadMessageReceivedEvent object`

    Delivery event written to the target thread's input stream when an agent-to-agent message arrives.

    - `type: "agent.thread_message_received"`

    - `id: string`

      Unique identifier for this event.

    - `content: array of BetaManagedAgentsTextBlock or BetaManagedAgentsImageBlock or BetaManagedAgentsDocumentBlock or BetaManagedAgentsRedactedBlock`

      Message content blocks.

      - `BetaManagedAgentsTextBlock object`

        Regular text content.

      - `BetaManagedAgentsImageBlock object`

        Image content specified directly as base64 data or as a reference via a URL.

      - `BetaManagedAgentsDocumentBlock object`

        Document content, either specified directly as base64 data, as text, or as a reference via a URL.

      - `BetaManagedAgentsRedactedBlock object`

        Placeholder for content withheld by Anthropic model policy.

    - `from_session_thread_id: string`

      Public `sthr_` ID of the thread that sent the message.

    - `processed_at: string`

      Timestamp when the message was received.

      format: date-time

    - `from_agent_name: optional string or null`

      Name of the callable agent this message came from. Absent when received from the primary agent.

  - `BetaManagedAgentsAgentThreadMessageSentEvent object`

    Observability event emitted to the sender's output stream when an agent-to-agent message is sent.

    - `type: "agent.thread_message_sent"`

    - `id: string`

      Unique identifier for this event.

    - `content: array of BetaManagedAgentsTextBlock or BetaManagedAgentsImageBlock or BetaManagedAgentsDocumentBlock or BetaManagedAgentsRedactedBlock`

      Message content blocks.

      - `BetaManagedAgentsTextBlock object`

        Regular text content.

      - `BetaManagedAgentsImageBlock object`

        Image content specified directly as base64 data or as a reference via a URL.

      - `BetaManagedAgentsDocumentBlock object`

        Document content, either specified directly as base64 data, as text, or as a reference via a URL.

      - `BetaManagedAgentsRedactedBlock object`

        Placeholder for content withheld by Anthropic model policy.

    - `processed_at: string`

      Timestamp when the message was sent.

      format: date-time

    - `to_session_thread_id: string`

      Public `sthr_` ID of the thread the message was sent to.

    - `to_agent_name: optional string or null`

      Name of the callable agent this message was sent to. Absent when sent to the primary agent.

  - `BetaManagedAgentsAgentThreadContextCompactedEvent object`

    Indicates that context compaction (summarization) occurred during the session.

    - `type: "agent.thread_context_compacted"`

    - `id: string`

      Unique identifier for this event.

    - `processed_at: string`

      Timestamp when compaction was processed.

      format: date-time

  - `BetaManagedAgentsSessionErrorEvent object`

    An error event indicating a problem occurred during session execution.

    - `type: "session.error"`

    - `id: string`

      Unique identifier for this event.

    - `error: BetaManagedAgentsUnknownErrorObject or BetaManagedAgentsModelOverloadedErrorObject or BetaManagedAgentsModelRateLimitedErrorObject or 17 more`

      - `BetaManagedAgentsUnknownErrorObject object`

        An unknown or unexpected error occurred during session execution. A fallback variant; clients that don't recognize a new error code can match on `retry_status` and `message` alone.

        - `type: "unknown_error"`

        - `message: string`

          Human-readable error description.

        - `retry_status: BetaManagedAgentsRetryStatusRetrying or BetaManagedAgentsRetryStatusExhausted or BetaManagedAgentsRetryStatusTerminal`

          What the client should do next.

          - `BetaManagedAgentsRetryStatusRetrying object`

            The server is retrying automatically. Client should wait; the same error type may fire again as retrying, then once as exhausted when the retry budget runs out.

            - `type: "retrying"`

          - `BetaManagedAgentsRetryStatusExhausted object`

            This turn is dead and the session returns to idle. Client may send a new prompt. User messages that the agent has not yet read stay queued for a later turn. If the session has `async_tools` enabled, it can stay `running` with no time limit. The client can send a new prompt before it goes idle, which can end open tool calls. It can also go idle with `requires_action` if a tool call still waits on the client.

            - `type: "exhausted"`

          - `BetaManagedAgentsRetryStatusTerminal object`

            The session encountered a terminal error and will transition to `terminated` state.

            - `type: "terminal"`

      - `BetaManagedAgentsModelOverloadedErrorObject object`

        The model is currently overloaded. Emitted after automatic retries are exhausted.

        - `type: "model_overloaded_error"`

        - `message: string`

          Human-readable error description.

        - `retry_status: BetaManagedAgentsRetryStatusRetrying or BetaManagedAgentsRetryStatusExhausted or BetaManagedAgentsRetryStatusTerminal`

          What the client should do next.

          - `BetaManagedAgentsRetryStatusRetrying object`

            The server is retrying automatically. Client should wait; the same error type may fire again as retrying, then once as exhausted when the retry budget runs out.

          - `BetaManagedAgentsRetryStatusExhausted object`

            This turn is dead and the session returns to idle. Client may send a new prompt. User messages that the agent has not yet read stay queued for a later turn. If the session has `async_tools` enabled, it can stay `running` with no time limit. The client can send a new prompt before it goes idle, which can end open tool calls. It can also go idle with `requires_action` if a tool call still waits on the client.

          - `BetaManagedAgentsRetryStatusTerminal object`

            The session encountered a terminal error and will transition to `terminated` state.

      - `BetaManagedAgentsModelRateLimitedErrorObject object`

        The model request was rate-limited.

        - `type: "model_rate_limited_error"`

        - `message: string`

          Human-readable error description.

        - `retry_status: BetaManagedAgentsRetryStatusRetrying or BetaManagedAgentsRetryStatusExhausted or BetaManagedAgentsRetryStatusTerminal`

          What the client should do next.

          - `BetaManagedAgentsRetryStatusRetrying object`

            The server is retrying automatically. Client should wait; the same error type may fire again as retrying, then once as exhausted when the retry budget runs out.

          - `BetaManagedAgentsRetryStatusExhausted object`

            This turn is dead and the session returns to idle. Client may send a new prompt. User messages that the agent has not yet read stay queued for a later turn. If the session has `async_tools` enabled, it can stay `running` with no time limit. The client can send a new prompt before it goes idle, which can end open tool calls. It can also go idle with `requires_action` if a tool call still waits on the client.

          - `BetaManagedAgentsRetryStatusTerminal object`

            The session encountered a terminal error and will transition to `terminated` state.

      - `BetaManagedAgentsModelRequestFailedErrorObject object`

        A model request failed for a reason other than overload or rate-limiting.

        - `type: "model_request_failed_error"`

        - `message: string`

          Human-readable error description.

        - `retry_status: BetaManagedAgentsRetryStatusRetrying or BetaManagedAgentsRetryStatusExhausted or BetaManagedAgentsRetryStatusTerminal`

          What the client should do next.

          - `BetaManagedAgentsRetryStatusRetrying object`

            The server is retrying automatically. Client should wait; the same error type may fire again as retrying, then once as exhausted when the retry budget runs out.

          - `BetaManagedAgentsRetryStatusExhausted object`

            This turn is dead and the session returns to idle. Client may send a new prompt. User messages that the agent has not yet read stay queued for a later turn. If the session has `async_tools` enabled, it can stay `running` with no time limit. The client can send a new prompt before it goes idle, which can end open tool calls. It can also go idle with `requires_action` if a tool call still waits on the client.

          - `BetaManagedAgentsRetryStatusTerminal object`

            The session encountered a terminal error and will transition to `terminated` state.

      - `BetaManagedAgentsMCPConnectionFailedErrorObject object`

        Failed to connect to an MCP server.

        - `type: "mcp_connection_failed_error"`

        - `mcp_server_name: string`

          Name of the MCP server that failed to connect.

        - `message: string`

          Human-readable error description.

        - `retry_status: BetaManagedAgentsRetryStatusRetrying or BetaManagedAgentsRetryStatusExhausted or BetaManagedAgentsRetryStatusTerminal`

          What the client should do next.

          - `BetaManagedAgentsRetryStatusRetrying object`

            The server is retrying automatically. Client should wait; the same error type may fire again as retrying, then once as exhausted when the retry budget runs out.

          - `BetaManagedAgentsRetryStatusExhausted object`

            This turn is dead and the session returns to idle. Client may send a new prompt. User messages that the agent has not yet read stay queued for a later turn. If the session has `async_tools` enabled, it can stay `running` with no time limit. The client can send a new prompt before it goes idle, which can end open tool calls. It can also go idle with `requires_action` if a tool call still waits on the client.

          - `BetaManagedAgentsRetryStatusTerminal object`

            The session encountered a terminal error and will transition to `terminated` state.

      - `BetaManagedAgentsMCPAuthenticationFailedErrorObject object`

        Authentication to an MCP server failed.

        - `type: "mcp_authentication_failed_error"`

        - `mcp_server_name: string`

          Name of the MCP server that failed authentication.

        - `message: string`

          Human-readable error description.

        - `retry_status: BetaManagedAgentsRetryStatusRetrying or BetaManagedAgentsRetryStatusExhausted or BetaManagedAgentsRetryStatusTerminal`

          What the client should do next.

          - `BetaManagedAgentsRetryStatusRetrying object`

            The server is retrying automatically. Client should wait; the same error type may fire again as retrying, then once as exhausted when the retry budget runs out.

          - `BetaManagedAgentsRetryStatusExhausted object`

            This turn is dead and the session returns to idle. Client may send a new prompt. User messages that the agent has not yet read stay queued for a later turn. If the session has `async_tools` enabled, it can stay `running` with no time limit. The client can send a new prompt before it goes idle, which can end open tool calls. It can also go idle with `requires_action` if a tool call still waits on the client.

          - `BetaManagedAgentsRetryStatusTerminal object`

            The session encountered a terminal error and will transition to `terminated` state.

      - `BetaManagedAgentsBillingErrorObject object`

        The caller's organization or workspace cannot make model requests — out of credits or spend limit reached. Retrying with the same credentials will not succeed; the caller must resolve the billing state.

        - `type: "billing_error"`

        - `message: string`

          Human-readable error description.

        - `retry_status: BetaManagedAgentsRetryStatusRetrying or BetaManagedAgentsRetryStatusExhausted or BetaManagedAgentsRetryStatusTerminal`

          What the client should do next.

          - `BetaManagedAgentsRetryStatusRetrying object`

            The server is retrying automatically. Client should wait; the same error type may fire again as retrying, then once as exhausted when the retry budget runs out.

          - `BetaManagedAgentsRetryStatusExhausted object`

            This turn is dead and the session returns to idle. Client may send a new prompt. User messages that the agent has not yet read stay queued for a later turn. If the session has `async_tools` enabled, it can stay `running` with no time limit. The client can send a new prompt before it goes idle, which can end open tool calls. It can also go idle with `requires_action` if a tool call still waits on the client.

          - `BetaManagedAgentsRetryStatusTerminal object`

            The session encountered a terminal error and will transition to `terminated` state.

      - `BetaManagedAgentsCredentialHostUnreachableErrorObject object`

        An `environment_variable` credential's `auth.networking.allowed_hosts` includes a host the environment's network policy does not permit.

        - `type: "credential_host_unreachable_error"`

        - `credential_id: string`

          ID of the affected credential.

        - `message: string`

          Human-readable error description.

        - `retry_status: BetaManagedAgentsRetryStatusRetrying or BetaManagedAgentsRetryStatusExhausted or BetaManagedAgentsRetryStatusTerminal`

          What the client should do next.

          - `BetaManagedAgentsRetryStatusRetrying object`

            The server is retrying automatically. Client should wait; the same error type may fire again as retrying, then once as exhausted when the retry budget runs out.

          - `BetaManagedAgentsRetryStatusExhausted object`

            This turn is dead and the session returns to idle. Client may send a new prompt. User messages that the agent has not yet read stay queued for a later turn. If the session has `async_tools` enabled, it can stay `running` with no time limit. The client can send a new prompt before it goes idle, which can end open tool calls. It can also go idle with `requires_action` if a tool call still waits on the client.

          - `BetaManagedAgentsRetryStatusTerminal object`

            The session encountered a terminal error and will transition to `terminated` state.

        - `vault_id: string`

          ID of the vault containing the affected credential.

      - `BetaManagedAgentsToolUseLimitReachedErrorObject object`

        The turn stopped at one of two limits on tool use, not because a request failed. One limit is on tool-use rounds (one model response that calls tools, plus running those tools, is one round). The other is on model responses in a row that each request a single tool call and are cut off by the model's output or context limit before the call is complete. None of those calls runs. `message` states the limit that applied. The thread goes idle with `stop_reason: retries_exhausted` (a child thread then terminates); the next `user.message` starts a new turn. If the session has `async_tools` enabled, the thread can stay `running` first. It can also go idle with `requires_action`, without terminating, if a tool call still waits on the client.

        - `type: "tool_use_limit_reached_error"`

        - `message: string`

          Human-readable error description.

        - `retry_status: BetaManagedAgentsRetryStatusRetrying or BetaManagedAgentsRetryStatusExhausted or BetaManagedAgentsRetryStatusTerminal`

          What the client should do next.

          - `BetaManagedAgentsRetryStatusRetrying object`

            The server is retrying automatically. Client should wait; the same error type may fire again as retrying, then once as exhausted when the retry budget runs out.

          - `BetaManagedAgentsRetryStatusExhausted object`

            This turn is dead and the session returns to idle. Client may send a new prompt. User messages that the agent has not yet read stay queued for a later turn. If the session has `async_tools` enabled, it can stay `running` with no time limit. The client can send a new prompt before it goes idle, which can end open tool calls. It can also go idle with `requires_action` if a tool call still waits on the client.

          - `BetaManagedAgentsRetryStatusTerminal object`

            The session encountered a terminal error and will transition to `terminated` state.

      - `BetaManagedAgentsCompactionLimitReachedErrorObject object`

        The turn stopped because the context was compacted the maximum number of times in a row without the model producing a message or a tool call, not because a request failed. The thread goes idle with `stop_reason: retries_exhausted` (a child thread then terminates); the next `user.message` starts a new turn. If the session has `async_tools` enabled, the thread can stay `running` first. It can also go idle with `requires_action`, without terminating, if a tool call still waits on the client.

        - `type: "compaction_limit_reached_error"`

        - `message: string`

          Human-readable error description.

        - `retry_status: BetaManagedAgentsRetryStatusRetrying or BetaManagedAgentsRetryStatusExhausted or BetaManagedAgentsRetryStatusTerminal`

          What the client should do next.

          - `BetaManagedAgentsRetryStatusRetrying object`

            The server is retrying automatically. Client should wait; the same error type may fire again as retrying, then once as exhausted when the retry budget runs out.

          - `BetaManagedAgentsRetryStatusExhausted object`

            This turn is dead and the session returns to idle. Client may send a new prompt. User messages that the agent has not yet read stay queued for a later turn. If the session has `async_tools` enabled, it can stay `running` with no time limit. The client can send a new prompt before it goes idle, which can end open tool calls. It can also go idle with `requires_action` if a tool call still waits on the client.

          - `BetaManagedAgentsRetryStatusTerminal object`

            The session encountered a terminal error and will transition to `terminated` state.

      - `BetaManagedAgentsRepositoryAuthenticationErrorObject object`

        The repository host rejected the credentials, or required credentials and received none.

        - `type: "repository_authentication_error"`

        - `message: string`

          Human-readable error description.

        - `repository_url: string or null`

          URL of the repository that could not be cloned. Null when it could not be identified.

        - `retry_status: BetaManagedAgentsRetryStatusRetrying or BetaManagedAgentsRetryStatusExhausted or BetaManagedAgentsRetryStatusTerminal`

          What the client should do next. Always `retrying`: the session keeps running without the repository.

          - `BetaManagedAgentsRetryStatusRetrying object`

            The server is retrying automatically. Client should wait; the same error type may fire again as retrying, then once as exhausted when the retry budget runs out.

          - `BetaManagedAgentsRetryStatusExhausted object`

            This turn is dead and the session returns to idle. Client may send a new prompt. User messages that the agent has not yet read stay queued for a later turn. If the session has `async_tools` enabled, it can stay `running` with no time limit. The client can send a new prompt before it goes idle, which can end open tool calls. It can also go idle with `requires_action` if a tool call still waits on the client.

          - `BetaManagedAgentsRetryStatusTerminal object`

            The session encountered a terminal error and will transition to `terminated` state.

      - `BetaManagedAgentsRepositoryForbiddenErrorObject object`

        The repository host refused access to the repository.

        - `type: "repository_forbidden_error"`

        - `message: string`

          Human-readable error description.

        - `repository_url: string or null`

          URL of the repository that could not be cloned. Null when it could not be identified.

        - `retry_status: BetaManagedAgentsRetryStatusRetrying or BetaManagedAgentsRetryStatusExhausted or BetaManagedAgentsRetryStatusTerminal`

          What the client should do next. Always `retrying`: the session keeps running without the repository.

          - `BetaManagedAgentsRetryStatusRetrying object`

            The server is retrying automatically. Client should wait; the same error type may fire again as retrying, then once as exhausted when the retry budget runs out.

          - `BetaManagedAgentsRetryStatusExhausted object`

            This turn is dead and the session returns to idle. Client may send a new prompt. User messages that the agent has not yet read stay queued for a later turn. If the session has `async_tools` enabled, it can stay `running` with no time limit. The client can send a new prompt before it goes idle, which can end open tool calls. It can also go idle with `requires_action` if a tool call still waits on the client.

          - `BetaManagedAgentsRetryStatusTerminal object`

            The session encountered a terminal error and will transition to `terminated` state.

      - `BetaManagedAgentsRepositoryNotFoundErrorObject object`

        The repository host reported the repository as not found.

        - `type: "repository_not_found_error"`

        - `message: string`

          Human-readable error description.

        - `repository_url: string or null`

          URL of the repository that could not be cloned. Null when it could not be identified.

        - `retry_status: BetaManagedAgentsRetryStatusRetrying or BetaManagedAgentsRetryStatusExhausted or BetaManagedAgentsRetryStatusTerminal`

          What the client should do next. Always `retrying`: the session keeps running without the repository.

          - `BetaManagedAgentsRetryStatusRetrying object`

            The server is retrying automatically. Client should wait; the same error type may fire again as retrying, then once as exhausted when the retry budget runs out.

          - `BetaManagedAgentsRetryStatusExhausted object`

            This turn is dead and the session returns to idle. Client may send a new prompt. User messages that the agent has not yet read stay queued for a later turn. If the session has `async_tools` enabled, it can stay `running` with no time limit. The client can send a new prompt before it goes idle, which can end open tool calls. It can also go idle with `requires_action` if a tool call still waits on the client.

          - `BetaManagedAgentsRetryStatusTerminal object`

            The session encountered a terminal error and will transition to `terminated` state.

      - `BetaManagedAgentsRepositoryCheckoutErrorObject object`

        The requested branch or commit does not exist in the repository.

        - `type: "repository_checkout_error"`

        - `message: string`

          Human-readable error description.

        - `repository_url: string or null`

          URL of the repository that could not be cloned. Null when it could not be identified.

        - `retry_status: BetaManagedAgentsRetryStatusRetrying or BetaManagedAgentsRetryStatusExhausted or BetaManagedAgentsRetryStatusTerminal`

          What the client should do next. Always `retrying`: the session keeps running without the repository.

          - `BetaManagedAgentsRetryStatusRetrying object`

            The server is retrying automatically. Client should wait; the same error type may fire again as retrying, then once as exhausted when the retry budget runs out.

          - `BetaManagedAgentsRetryStatusExhausted object`

            This turn is dead and the session returns to idle. Client may send a new prompt. User messages that the agent has not yet read stay queued for a later turn. If the session has `async_tools` enabled, it can stay `running` with no time limit. The client can send a new prompt before it goes idle, which can end open tool calls. It can also go idle with `requires_action` if a tool call still waits on the client.

          - `BetaManagedAgentsRetryStatusTerminal object`

            The session encountered a terminal error and will transition to `terminated` state.

      - `BetaManagedAgentsRepositoryCloneErrorObject object`

        The repository could not be cloned.

        - `type: "repository_clone_error"`

        - `message: string`

          Human-readable error description.

        - `repository_url: string or null`

          URL of the repository that could not be cloned. Null when it could not be identified.

        - `retry_status: BetaManagedAgentsRetryStatusRetrying or BetaManagedAgentsRetryStatusExhausted or BetaManagedAgentsRetryStatusTerminal`

          What the client should do next. Always `retrying`: the session keeps running without the repository.

          - `BetaManagedAgentsRetryStatusRetrying object`

            The server is retrying automatically. Client should wait; the same error type may fire again as retrying, then once as exhausted when the retry budget runs out.

          - `BetaManagedAgentsRetryStatusExhausted object`

            This turn is dead and the session returns to idle. Client may send a new prompt. User messages that the agent has not yet read stay queued for a later turn. If the session has `async_tools` enabled, it can stay `running` with no time limit. The client can send a new prompt before it goes idle, which can end open tool calls. It can also go idle with `requires_action` if a tool call still waits on the client.

          - `BetaManagedAgentsRetryStatusTerminal object`

            The session encountered a terminal error and will transition to `terminated` state.

      - `BetaManagedAgentsMediaDownloadFailedErrorObject object`

        The agent went on without an image or document, because its URL could not be downloaded.

        - `type: "media_download_failed_error"`

        - `content_index: number or null`

          The block's zero-based position in that event's `content`. Null when the position is not known.

          format: int32

        - `event_id: string or null`

          The `id` of the event whose `content` holds the block. Null when the event is not known.

        - `message: string`

          Human-readable error description.

        - `retry_status: BetaManagedAgentsRetryStatusRetrying or BetaManagedAgentsRetryStatusExhausted or BetaManagedAgentsRetryStatusTerminal`

          What the client should do next. Always `retrying`: the session keeps running without the content block.

          - `BetaManagedAgentsRetryStatusRetrying object`

            The server is retrying automatically. Client should wait; the same error type may fire again as retrying, then once as exhausted when the retry budget runs out.

          - `BetaManagedAgentsRetryStatusExhausted object`

            This turn is dead and the session returns to idle. Client may send a new prompt. User messages that the agent has not yet read stay queued for a later turn. If the session has `async_tools` enabled, it can stay `running` with no time limit. The client can send a new prompt before it goes idle, which can end open tool calls. It can also go idle with `requires_action` if a tool call still waits on the client.

          - `BetaManagedAgentsRetryStatusTerminal object`

            The session encountered a terminal error and will transition to `terminated` state.

      - `BetaManagedAgentsMediaProcessingFailedErrorObject object`

        The agent went on without an image or document, because its content could not be read.

        - `type: "media_processing_failed_error"`

        - `content_index: number or null`

          The block's zero-based position in that event's `content`. Null when the position is not known.

          format: int32

        - `event_id: string or null`

          The `id` of the event whose `content` holds the block. Null when the event is not known.

        - `message: string`

          Human-readable error description.

        - `retry_status: BetaManagedAgentsRetryStatusRetrying or BetaManagedAgentsRetryStatusExhausted or BetaManagedAgentsRetryStatusTerminal`

          What the client should do next. Always `retrying`: the session keeps running without the content block.

          - `BetaManagedAgentsRetryStatusRetrying object`

            The server is retrying automatically. Client should wait; the same error type may fire again as retrying, then once as exhausted when the retry budget runs out.

          - `BetaManagedAgentsRetryStatusExhausted object`

            This turn is dead and the session returns to idle. Client may send a new prompt. User messages that the agent has not yet read stay queued for a later turn. If the session has `async_tools` enabled, it can stay `running` with no time limit. The client can send a new prompt before it goes idle, which can end open tool calls. It can also go idle with `requires_action` if a tool call still waits on the client.

          - `BetaManagedAgentsRetryStatusTerminal object`

            The session encountered a terminal error and will transition to `terminated` state.

      - `BetaManagedAgentsImageDimensionsTooLargeErrorObject object`

        The agent went on without an image, because its width or height is over the limit. The limit is lower on a model request with many images.

        - `type: "image_dimensions_too_large_error"`

        - `content_index: number or null`

          The block's zero-based position in that event's `content`. Null when the position is not known.

          format: int32

        - `event_id: string or null`

          The `id` of the event whose `content` holds the block. Null when the event is not known.

        - `message: string`

          Human-readable error description.

        - `retry_status: BetaManagedAgentsRetryStatusRetrying or BetaManagedAgentsRetryStatusExhausted or BetaManagedAgentsRetryStatusTerminal`

          What the client should do next. Always `retrying`: the session keeps running without the content block.

          - `BetaManagedAgentsRetryStatusRetrying object`

            The server is retrying automatically. Client should wait; the same error type may fire again as retrying, then once as exhausted when the retry budget runs out.

          - `BetaManagedAgentsRetryStatusExhausted object`

            This turn is dead and the session returns to idle. Client may send a new prompt. User messages that the agent has not yet read stay queued for a later turn. If the session has `async_tools` enabled, it can stay `running` with no time limit. The client can send a new prompt before it goes idle, which can end open tool calls. It can also go idle with `requires_action` if a tool call still waits on the client.

          - `BetaManagedAgentsRetryStatusTerminal object`

            The session encountered a terminal error and will transition to `terminated` state.

      - `BetaManagedAgentsFileNotFoundErrorObject object`

        The agent went on without an image or document, because its File no longer exists or the session cannot access it.

        - `type: "file_not_found_error"`

        - `content_index: number or null`

          The block's zero-based position in that event's `content`. Null when the position is not known.

          format: int32

        - `event_id: string or null`

          The `id` of the event whose `content` holds the block. Null when the event is not known.

        - `message: string`

          Human-readable error description.

        - `retry_status: BetaManagedAgentsRetryStatusRetrying or BetaManagedAgentsRetryStatusExhausted or BetaManagedAgentsRetryStatusTerminal`

          What the client should do next. Always `retrying`: the session keeps running without the content block.

          - `BetaManagedAgentsRetryStatusRetrying object`

            The server is retrying automatically. Client should wait; the same error type may fire again as retrying, then once as exhausted when the retry budget runs out.

          - `BetaManagedAgentsRetryStatusExhausted object`

            This turn is dead and the session returns to idle. Client may send a new prompt. User messages that the agent has not yet read stay queued for a later turn. If the session has `async_tools` enabled, it can stay `running` with no time limit. The client can send a new prompt before it goes idle, which can end open tool calls. It can also go idle with `requires_action` if a tool call still waits on the client.

          - `BetaManagedAgentsRetryStatusTerminal object`

            The session encountered a terminal error and will transition to `terminated` state.

      - `BetaManagedAgentsMediaRejectedErrorObject object`

        The agent went on without an image or document, because a model request was rejected for a cause that has no type of its own. The image or document may be fine.

        - `type: "media_rejected_error"`

        - `content_index: number or null`

          The block's zero-based position in that event's `content`. Null when the position is not known.

          format: int32

        - `event_id: string or null`

          The `id` of the event whose `content` holds the block. Null when the event is not known.

        - `message: string`

          Human-readable error description.

        - `retry_status: BetaManagedAgentsRetryStatusRetrying or BetaManagedAgentsRetryStatusExhausted or BetaManagedAgentsRetryStatusTerminal`

          What the client should do next. Always `retrying`: the session keeps running without the content block.

          - `BetaManagedAgentsRetryStatusRetrying object`

            The server is retrying automatically. Client should wait; the same error type may fire again as retrying, then once as exhausted when the retry budget runs out.

          - `BetaManagedAgentsRetryStatusExhausted object`

            This turn is dead and the session returns to idle. Client may send a new prompt. User messages that the agent has not yet read stay queued for a later turn. If the session has `async_tools` enabled, it can stay `running` with no time limit. The client can send a new prompt before it goes idle, which can end open tool calls. It can also go idle with `requires_action` if a tool call still waits on the client.

          - `BetaManagedAgentsRetryStatusTerminal object`

            The session encountered a terminal error and will transition to `terminated` state.

    - `processed_at: string`

      Timestamp when the error occurred.

      format: date-time

  - `BetaManagedAgentsSessionStatusRescheduledEvent object`

    Indicates the session is recovering from an error state and is rescheduled for execution.

    - `type: "session.status_rescheduled"`

    - `id: string`

      Unique identifier for this event.

    - `processed_at: string`

      Timestamp of status change.

      format: date-time

  - `BetaManagedAgentsSessionStatusRunningEvent object`

    Indicates the session is actively running and the agent is working.

    - `type: "session.status_running"`

    - `id: string`

      Unique identifier for this event.

    - `processed_at: string`

      Timestamp of status change.

      format: date-time

  - `BetaManagedAgentsSessionStatusIdleEvent object`

    Indicates the agent has paused and is awaiting user input.

    - `type: "session.status_idle"`

    - `id: string`

      Unique identifier for this event.

    - `processed_at: string`

      Timestamp of status change.

      format: date-time

    - `stop_details: BetaManagedAgentsSessionRefusalStopDetails or null`

      Structured information about why the session stopped. `null` when there is nothing more to report.

      - `type: "refusal"`

      - `category: "cyber" or "bio" or "frontier_llm" or 3 more or null`

        The policy category that triggered the refusal, or `null` when there is no named category. New values can be added over time.

        - `"cyber"`

        - `"bio"`

        - `"frontier_llm"`

        - `"reasoning_extraction"`

        - `"general_harms"`

        - `"cryptanalysis"`

      - `explanation: string or null`

        Human-readable explanation of the refusal, or `null` when none is available. The wording can change, so do not parse it.

    - `stop_reason: BetaManagedAgentsSessionEndTurn or BetaManagedAgentsSessionRequiresAction or BetaManagedAgentsSessionRetriesExhausted or 2 more`

      - `BetaManagedAgentsSessionEndTurn object`

        The agent completed its turn naturally and is ready for the next user message.

        - `type: "end_turn"`

      - `BetaManagedAgentsSessionRequiresAction object`

        The agent is idle waiting on one or more blocking user-input events (tool confirmation, custom tool result, etc.). Resolving all of them transitions the session back to running. If the session has `async_tools` enabled, it can also go back to running after some of them are resolved, after an accepted `user.message`, or with no input from the client.

        - `type: "requires_action"`

        - `event_ids: array of string`

          The ids of events the agent is blocked on. Resolving fewer than all re-emits `session.status_idle` with the remainder. If the session has `async_tools` enabled, it can go to `running` first, and the next idle event can list other ids. Several idle events can list the same id, so execute each call only once.

      - `BetaManagedAgentsSessionRetriesExhausted object`

        The turn ended because repeated errors exhausted the retry budget or an error escalated to `retry_status: 'exhausted'`.

        - `type: "retries_exhausted"`

      - `BetaManagedAgentsSessionBudgetReached object`

        The agent stopped because the session's tracked list cost reached its budget, or because its usage includes a model with no list price (which the budget cannot measure). Raise the budget to continue — or, if raising is rejected because a model has no list price, remove the budget.

        - `type: "budget_reached"`

      - `BetaManagedAgentsSessionRefusal object`

        The turn ended because the model's response was refused, for example by a safety classifier.

        - `type: "refusal"`

  - `BetaManagedAgentsSessionStatusTerminatedEvent object`

    Indicates the session has terminated, either due to an error or completion.

    - `type: "session.status_terminated"`

    - `id: string`

      Unique identifier for this event.

    - `processed_at: string`

      Timestamp of status change.

      format: date-time

  - `BetaManagedAgentsSessionThreadCreatedEvent object`

    Emitted when a child thread is created. Written to the parent thread's output stream so clients observing the session see child creation.

    - `type: "session.thread_created"`

    - `id: string`

      Unique identifier for this event.

    - `agent_name: string`

      Name of the callable agent the thread runs.

    - `processed_at: string`

      Timestamp when the thread was created.

      format: date-time

    - `session_thread_id: string`

      Public `sthr_` ID of the newly created thread.

    - `workflow_run_id: string or null`

      Identifier of the workflow run that created the thread, or `null` for any other thread.

  - `BetaManagedAgentsSpanOutcomeEvaluationStartEvent object`

    Emitted when an outcome evaluation cycle begins.

    - `type: "span.outcome_evaluation_start"`

    - `id: string`

      Unique identifier for this event.

    - `iteration: number`

      0-indexed revision cycle. 0 is the first evaluation; 1 is the re-evaluation after the first revision; etc.

      format: int32

    - `outcome_id: string`

      The `outc_` ID of the outcome being evaluated.

    - `processed_at: string`

      Timestamp when outcome evaluation started.

      format: date-time

  - `BetaManagedAgentsSpanOutcomeEvaluationEndEvent object`

    Emitted when an outcome evaluation cycle completes. Carries the verdict and aggregate token usage. A verdict of `needs_revision` means another evaluation cycle follows; `satisfied`, `max_iterations_reached`, `failed`, or `interrupted` are terminal — no further evaluation cycles follow.

    - `type: "span.outcome_evaluation_end"`

    - `id: string`

      Unique identifier for this event.

    - `explanation: string`

      Human-readable explanation of the verdict. For `needs_revision`, describes which criteria failed and why.

    - `iteration: number`

      0-indexed revision cycle, matching the corresponding `span.outcome_evaluation_start`.

      format: int32

    - `outcome_evaluation_start_id: string`

      The id of the corresponding `span.outcome_evaluation_start` event.

    - `outcome_id: string`

      The `outc_` ID of the outcome being evaluated.

    - `processed_at: string`

      Timestamp when outcome evaluation ended.

      format: date-time

    - `result: string`

      Evaluation verdict. 'satisfied': criteria met, session goes idle. 'needs_revision': criteria not met, another revision cycle follows. 'max_iterations_reached': evaluation budget exhausted with criteria still unmet — one final acknowledgment turn follows before the session goes idle, but no further evaluation runs. 'failed': grader determined the rubric does not apply to the deliverables. 'interrupted': user sent an interrupt while evaluation was in progress.

    - `usage: BetaManagedAgentsSpanModelUsage`

      Aggregate token usage for this evaluation cycle. Sums across all grader model requests within the cycle.

      - `cache_creation_input_tokens: number`

        Tokens used to create prompt cache in this request.

        format: int32

      - `cache_read_input_tokens: number`

        Tokens read from prompt cache in this request.

        format: int32

      - `input_tokens: number`

        Input tokens consumed by this request.

        format: int32

      - `output_tokens: number`

        Output tokens generated by this request.

        format: int32

      - `speed: optional "standard" or "fast" or null`

        Inference speed tier this request actually ran at. Mirrors `usage.speed` on /v1/messages. Only present when the fast-mode beta is active.

        - `"standard"`

        - `"fast"`

  - `BetaManagedAgentsSpanModelRequestStartEvent object`

    Emitted when a model request is initiated by the agent.

    - `type: "span.model_request_start"`

    - `id: string`

      Unique identifier for this event.

    - `processed_at: string`

      Timestamp when the model request started.

      format: date-time

  - `BetaManagedAgentsSpanModelRequestEndEvent object`

    Emitted when a model request completes.

    - `type: "span.model_request_end"`

    - `id: string`

      Unique identifier for this event.

    - `is_error: boolean or null`

      Whether the model request resulted in an error.

    - `model_request_start_id: string`

      The id of the corresponding `span.model_request_start` event.

    - `model_usage: BetaManagedAgentsSpanModelUsage`

      Token usage for this model request.

    - `processed_at: string`

      Timestamp when the model request completed.

      format: date-time

  - `BetaManagedAgentsSpanOutcomeEvaluationOngoingEvent object`

    Periodic heartbeat emitted while an outcome evaluation cycle is in progress. Distinguishes 'evaluation is actively running' from 'evaluation is stuck' between the corresponding `span.outcome_evaluation_start` and `span.outcome_evaluation_end` events.

    - `type: "span.outcome_evaluation_ongoing"`

    - `id: string`

      Unique identifier for this event.

    - `iteration: number`

      0-indexed revision cycle, matching the corresponding `span.outcome_evaluation_start`.

      format: int32

    - `outcome_id: string`

      The `outc_` ID of the outcome being evaluated.

    - `processed_at: string`

      Timestamp when this heartbeat was emitted.

      format: date-time

  - `BetaManagedAgentsUserDefineOutcomeEvent object`

    Echo of a `user.define_outcome` input event. Carries the server-generated `outcome_id` that subsequent `span.outcome_evaluation_*` events reference.

    - `type: "user.define_outcome"`

    - `id: string`

      Unique identifier for this event.

    - `description: string`

      What the agent should produce. Copied from the input event.

    - `max_iterations: number or null`

      Evaluate-then-revise cycles before giving up. Default 3, max 20.

      format: int32

    - `outcome_id: string`

      Server-generated `outc_` ID for this outcome. Referenced by `span.outcome_evaluation_*` events and the session's `outcome_evaluations` list.

    - `processed_at: string`

      Timestamp when the outcome was accepted.

      format: date-time

    - `rubric: BetaManagedAgentsFileRubric or BetaManagedAgentsTextRubric`

      How to grade the outcome. File rubrics are currently resolved to their text content; clients should handle both variants.

      - `BetaManagedAgentsFileRubric object`

        Rubric referenced by a file uploaded via the Files API.

        - `type: "file"`

        - `file_id: string`

          ID of the rubric file.

      - `BetaManagedAgentsTextRubric object`

        Rubric content provided inline as text.

        - `type: "text"`

        - `content: string`

          Rubric content. Plain text or markdown — the grader treats it as freeform text.

  - `BetaManagedAgentsSessionDeletedEvent object`

    Emitted when a session has been deleted. Terminates any active event stream — no further events will be emitted for this session.

    - `type: "session.deleted"`

    - `id: string`

      Unique identifier for this event.

    - `processed_at: string`

      Timestamp when the session was deleted.

      format: date-time

  - `BetaManagedAgentsSessionThreadStatusRunningEvent object`

    A session thread has begun executing. Emitted on the thread's own stream and cross-posted to the primary stream for child threads.

    - `type: "session.thread_status_running"`

    - `id: string`

      Unique identifier for this event.

    - `agent_name: string`

      Name of the agent the thread runs.

    - `processed_at: string`

      Timestamp of the status transition.

      format: date-time

    - `session_thread_id: string`

      Public sthr_ ID of the thread that started running.

  - `BetaManagedAgentsSessionThreadStatusIdleEvent object`

    A session thread has yielded and is awaiting input. Emitted on the thread's own stream and cross-posted to the primary stream for child threads.

    - `type: "session.thread_status_idle"`

    - `id: string`

      Unique identifier for this event.

    - `agent_name: string`

      Name of the agent the thread runs.

    - `processed_at: string`

      Timestamp of the status transition.

      format: date-time

    - `session_thread_id: string`

      Public sthr_ ID of the thread that went idle.

    - `stop_details: BetaManagedAgentsSessionRefusalStopDetails or null`

      Structured information about why the thread stopped. `null` when there is nothing more to report.

    - `stop_reason: BetaManagedAgentsSessionEndTurn or BetaManagedAgentsSessionRequiresAction or BetaManagedAgentsSessionRetriesExhausted or 2 more`

      - `BetaManagedAgentsSessionEndTurn object`

        The agent completed its turn naturally and is ready for the next user message.

      - `BetaManagedAgentsSessionRequiresAction object`

        The agent is idle waiting on one or more blocking user-input events (tool confirmation, custom tool result, etc.). Resolving all of them transitions the session back to running. If the session has `async_tools` enabled, it can also go back to running after some of them are resolved, after an accepted `user.message`, or with no input from the client.

      - `BetaManagedAgentsSessionRetriesExhausted object`

        The turn ended because repeated errors exhausted the retry budget or an error escalated to `retry_status: 'exhausted'`.

      - `BetaManagedAgentsSessionBudgetReached object`

        The agent stopped because the session's tracked list cost reached its budget, or because its usage includes a model with no list price (which the budget cannot measure). Raise the budget to continue — or, if raising is rejected because a model has no list price, remove the budget.

      - `BetaManagedAgentsSessionRefusal object`

        The turn ended because the model's response was refused, for example by a safety classifier.

  - `BetaManagedAgentsSessionThreadStatusTerminatedEvent object`

    A session thread has terminated and will accept no further input. Emitted on the thread's own stream and cross-posted to the primary stream for child threads.

    - `type: "session.thread_status_terminated"`

    - `id: string`

      Unique identifier for this event.

    - `agent_name: string`

      Name of the agent the thread runs.

    - `processed_at: string`

      Timestamp of the status transition.

      format: date-time

    - `session_thread_id: string`

      Public sthr_ ID of the thread that terminated.

  - `BetaManagedAgentsUserToolResultEvent object`

    Event sent by the client providing the result of an agent-toolset tool execution. Only valid on `self_hosted` environments, where sandbox-routed tools are executed by the client rather than the server.

    - `type: "user.tool_result"`

    - `id: string`

      Unique identifier for this event.

    - `tool_use_id: string`

      The id of the `agent.tool_use` event this result corresponds to, which can be found in the last `session.status_idle` [event's](https://platform.claude.com/docs/en/api/beta/sessions/events/list?sdk=http#beta_managed_agents_session_requires_action.event_ids) `stop_reason.event_ids` field. If the session has `async_tools` enabled, the session may never enter the idle state, so watch for `agent.tool_use` events and not session status. Run a call only if its `evaluated_permission` is `allow`, or after a `user.tool_confirmation` allows it.

    - `content: optional array of BetaManagedAgentsTextBlock or BetaManagedAgentsImageBlock or BetaManagedAgentsDocumentBlock or BetaManagedAgentsSearchResultBlock`

      The result content returned by the tool.

      - `BetaManagedAgentsTextBlock object`

        Regular text content.

      - `BetaManagedAgentsImageBlock object`

        Image content specified directly as base64 data or as a reference via a URL.

      - `BetaManagedAgentsDocumentBlock object`

        Document content, either specified directly as base64 data, as text, or as a reference via a URL.

      - `BetaManagedAgentsSearchResultBlock object`

        A block containing a web search result.

    - `is_error: optional boolean or null`

      Whether the tool execution resulted in an error.

    - `processed_at: optional string or null`

      Timestamp when this result was processed.

      format: date-time

    - `session_thread_id: optional string or null`

      Set by the server to the subagent thread this result was routed to. Omitted when it was routed to the primary thread.

  - `BetaManagedAgentsSessionThreadStatusRescheduledEvent object`

    A session thread hit a transient error and is retrying automatically. Emitted on the thread's own stream and cross-posted to the primary stream for child threads.

    - `type: "session.thread_status_rescheduled"`

    - `id: string`

      Unique identifier for this event.

    - `agent_name: string`

      Name of the agent the thread runs.

    - `processed_at: string`

      Timestamp of the status transition.

      format: date-time

    - `session_thread_id: string`

      Public sthr_ ID of the thread that is retrying.

  - `BetaManagedAgentsSessionUpdatedEvent object`

    Emitted when an UpdateSession request changed at least one field. Carries only the fields that changed; absent fields were not part of the update. The new configuration applies from the next turn.

    - `type: "session.updated"`

    - `id: string`

      Unique identifier for this event.

    - `processed_at: string`

      Timestamp when the update was applied.

      format: date-time

    - `agent: optional BetaManagedAgentsSessionAgent or null`

      The session's effective agent configuration after the update. Present only when the update changed `agent` (tools or mcp_servers); when present it is the full materialised snapshot, not a diff.

      - `type: "agent"`

      - `id: string`

      - `description: string or null`

      - `execution_identity: BetaManagedAgentsExecutionIdentity`

        Execution principal snapshotted from the agent at session creation. Always present; `{"type": "service_account"}` when runs carry no customer-named principal.

        - `BetaManagedAgentsAWSRoleExecutionIdentity object`

          An AWS IAM role principal as returned in API responses.

          - `type: "aws_role"`

          - `role_arn: string`

            The IAM role's ARN.

        - `BetaManagedAgentsServiceAccountExecutionIdentity object`

          The Anthropic-managed service account as returned in API responses.

          - `type: "service_account"`

      - `mcp_servers: array of BetaManagedAgentsMCPServerURLDefinition`

        - `type: "url"`

        - `name: string`

        - `url: string`

      - `model: BetaManagedAgentsModelConfig`

        Model identifier and configuration.

        - `id: BetaManagedAgentsModel`

          The model that will power your agent.

          See [models](https://docs.anthropic.com/en/docs/models-overview) for additional details and options.

          - `"claude-opus-5-6"`

            Powerful intelligence for coding, knowledge work, and long-running agents

          - `"claude-sonnet-5-6"`

            Efficient model for coding and agents

          - `"claude-fable-5-2"`

            Built for the most ambitious work in coding, enterprise workflows, and the sciences

          - `"claude-haiku-5-5"`

            Fastest model for high-volume, real-time tasks

          - `"claude-sonnet-5-5"`

            Efficient model for coding and agents

          - `"claude-opus-5-5"`

            Powerful intelligence for coding, knowledge work, and long-running agents

          - `"claude-fable-5-1"`

            Frontier intelligence for ambitious tasks across coding, scientific discovery, and enterprise workflows

          - `"claude-sonnet-5"`

            Efficient model for coding and agents

          - `"claude-fable-5"`

            Next generation of intelligence for the hardest knowledge work and coding problems

          - `"claude-opus-5"`

            Powerful intelligence for long-running agents and coding

          - `"claude-opus-4-8"`

            Powerful intelligence for long-running agents and coding

          - `"claude-opus-4-7"`

            Powerful intelligence for long-running agents and coding

          - `"claude-opus-4-6"`

            Powerful intelligence for long-running agents and coding

          - `"claude-sonnet-4-6"`

            Best combination of speed and intelligence

          - `"claude-haiku-4-5"`

          - `"claude-haiku-4-5-20251001"`

          - `"claude-opus-4-5"`

            **Deprecated**: Will reach end-of-life on January 22, 2027. Please migrate to claude-opus-5-5. Visit https://docs.anthropic.com/en/docs/resources/model-deprecations for more information.

            Powerful intelligence for long-running agents and coding

          - `"claude-opus-4-5-20251101"`

            **Deprecated**: Will reach end-of-life on January 22, 2027. Please migrate to claude-opus-5-5. Visit https://docs.anthropic.com/en/docs/resources/model-deprecations for more information.

            Powerful intelligence for long-running agents and coding

          - `string`

        - `effort: optional BetaManagedAgentsEffortLow or BetaManagedAgentsEffortMedium or BetaManagedAgentsEffortHigh or 2 more`

          How hard Claude works on each inference call. One of `low`, `medium`, `high`, `xhigh`, `max`. Always present; resolved to the per-model default at save time when not supplied.

          - `BetaManagedAgentsEffortLow object`

            Low effort. Favors latency over reasoning depth.

            - `type: "low"`

          - `BetaManagedAgentsEffortMedium object`

            Medium effort. Balances latency and reasoning depth.

            - `type: "medium"`

          - `BetaManagedAgentsEffortHigh object`

            High effort. Favors reasoning depth.

            - `type: "high"`

          - `BetaManagedAgentsEffortXHigh object`

            Extra-high effort. Not all models accept this level.

            - `type: "xhigh"`

          - `BetaManagedAgentsEffortMax object`

            Maximum effort. Favors reasoning depth over latency.

            - `type: "max"`

        - `inference_geo: optional string`

          Geographic region for model inference. When unset, requests fall through to the workspace's default_inference_geo.

        - `speed: optional "standard" or "fast"`

          Inference speed mode. `fast` provides significantly faster output token generation at premium pricing. Defaults to `standard`. Not all models support `fast`; invalid combinations are rejected at create time.

          - `"standard"`

          - `"fast"`

      - `multiagent: BetaManagedAgentsSessionMultiagent or null`

        Resolved multiagent orchestration configuration. Null when the agent is single-threaded.

        - `BetaManagedAgentsSessionMultiagentCoordinator object`

          Resolved coordinator topology with full agent definitions for each roster member.

          - `type: "coordinator"`

          - `agents: array of BetaManagedAgentsSessionThreadAgent or BetaManagedAgentsAdvisor`

            Full `agent` definitions the coordinator may spawn as session threads.

            - `BetaManagedAgentsSessionThreadAgent object`

              Resolved `agent` definition for a single `session_thread`. Snapshot of the agent at thread creation time. The multiagent roster is not repeated here; read it from `Session.agent`.

              - `type: "agent"`

              - `id: string`

              - `description: string or null`

              - `execution_identity: BetaManagedAgentsExecutionIdentity`

                Execution principal snapshotted from the agent at session creation. Always present; `{"type": "service_account"}` when runs carry no customer-named principal.

              - `mcp_servers: array of BetaManagedAgentsMCPServerURLDefinition`

                - `type: "url"`

                - `name: string`

                - `url: string`

              - `model: BetaManagedAgentsModelConfig`

                Model identifier and configuration.

              - `name: string`

              - `skills: array of BetaManagedAgentsAnthropicSkill or BetaManagedAgentsCustomSkill`

                - `BetaManagedAgentsAnthropicSkill object`

                  A resolved Anthropic-managed skill.

                  - `type: "anthropic"`

                  - `skill_id: string`

                  - `version: string`

                - `BetaManagedAgentsCustomSkill object`

                  A resolved user-created custom skill.

                  - `type: "custom"`

                  - `skill_id: string`

                  - `version: string`

              - `system: string or null`

              - `tools: array of BetaManagedAgentsAgentToolset20260401 or BetaManagedAgentsMCPToolset or BetaManagedAgentsCustomTool`

                - `BetaManagedAgentsAgentToolset20260401 object`

                  - `type: "agent_toolset_20260401"`

                  - `configs: array of BetaManagedAgentsAgentToolConfig`

                    - `BetaManagedAgentsBashToolConfig object`

                      Configuration for the bash tool.

                      - `type: "bash"`

                      - `enabled: boolean`

                      - `name: "bash"`

                      - `permission_policy: BetaManagedAgentsAlwaysAllowPolicy or BetaManagedAgentsAlwaysAskPolicy or BetaManagedAgentsAutoPolicy`

                        Permission policy for tool execution.

                        - `BetaManagedAgentsAlwaysAllowPolicy object`

                          Tool calls are automatically approved without user confirmation.

                          - `type: "always_allow"`

                        - `BetaManagedAgentsAlwaysAskPolicy object`

                          Tool calls require user confirmation before execution.

                          - `type: "always_ask"`

                        - `BetaManagedAgentsAutoPolicy object`

                          The server decides each tool call individually: it judges, from the tool, its input, and the session content so far, whether the call is safe to execute or high-risk, and evaluates it to allow when judged safe and to deny when judged high-risk. A call the server cannot reach a judgement on evaluates to ask, or for some causes to deny, for example when the organization is out of credits or has reached a spend limit.

                          - `type: "auto"`

                    - `BetaManagedAgentsEditToolConfig object`

                      Configuration for the edit tool.

                      - `type: "edit"`

                      - `enabled: boolean`

                      - `name: "edit"`

                      - `permission_policy: BetaManagedAgentsAlwaysAllowPolicy or BetaManagedAgentsAlwaysAskPolicy or BetaManagedAgentsAutoPolicy`

                        Permission policy for tool execution.

                        - `BetaManagedAgentsAlwaysAllowPolicy object`

                          Tool calls are automatically approved without user confirmation.

                        - `BetaManagedAgentsAlwaysAskPolicy object`

                          Tool calls require user confirmation before execution.

                        - `BetaManagedAgentsAutoPolicy object`

                          The server decides each tool call individually: it judges, from the tool, its input, and the session content so far, whether the call is safe to execute or high-risk, and evaluates it to allow when judged safe and to deny when judged high-risk. A call the server cannot reach a judgement on evaluates to ask, or for some causes to deny, for example when the organization is out of credits or has reached a spend limit.

                    - `BetaManagedAgentsReadToolConfig object`

                      Configuration for the read tool.

                      - `type: "read"`

                      - `enabled: boolean`

                      - `name: "read"`

                      - `permission_policy: BetaManagedAgentsAlwaysAllowPolicy or BetaManagedAgentsAlwaysAskPolicy or BetaManagedAgentsAutoPolicy`

                        Permission policy for tool execution.

                        - `BetaManagedAgentsAlwaysAllowPolicy object`

                          Tool calls are automatically approved without user confirmation.

                        - `BetaManagedAgentsAlwaysAskPolicy object`

                          Tool calls require user confirmation before execution.

                        - `BetaManagedAgentsAutoPolicy object`

                          The server decides each tool call individually: it judges, from the tool, its input, and the session content so far, whether the call is safe to execute or high-risk, and evaluates it to allow when judged safe and to deny when judged high-risk. A call the server cannot reach a judgement on evaluates to ask, or for some causes to deny, for example when the organization is out of credits or has reached a spend limit.

                    - `BetaManagedAgentsWriteToolConfig object`

                      Configuration for the write tool.

                      - `type: "write"`

                      - `enabled: boolean`

                      - `name: "write"`

                      - `permission_policy: BetaManagedAgentsAlwaysAllowPolicy or BetaManagedAgentsAlwaysAskPolicy or BetaManagedAgentsAutoPolicy`

                        Permission policy for tool execution.

                        - `BetaManagedAgentsAlwaysAllowPolicy object`

                          Tool calls are automatically approved without user confirmation.

                        - `BetaManagedAgentsAlwaysAskPolicy object`

                          Tool calls require user confirmation before execution.

                        - `BetaManagedAgentsAutoPolicy object`

                          The server decides each tool call individually: it judges, from the tool, its input, and the session content so far, whether the call is safe to execute or high-risk, and evaluates it to allow when judged safe and to deny when judged high-risk. A call the server cannot reach a judgement on evaluates to ask, or for some causes to deny, for example when the organization is out of credits or has reached a spend limit.

                    - `BetaManagedAgentsGlobToolConfig object`

                      Configuration for the glob tool.

                      - `type: "glob"`

                      - `enabled: boolean`

                      - `name: "glob"`

                      - `permission_policy: BetaManagedAgentsAlwaysAllowPolicy or BetaManagedAgentsAlwaysAskPolicy or BetaManagedAgentsAutoPolicy`

                        Permission policy for tool execution.

                        - `BetaManagedAgentsAlwaysAllowPolicy object`

                          Tool calls are automatically approved without user confirmation.

                        - `BetaManagedAgentsAlwaysAskPolicy object`

                          Tool calls require user confirmation before execution.

                        - `BetaManagedAgentsAutoPolicy object`

                          The server decides each tool call individually: it judges, from the tool, its input, and the session content so far, whether the call is safe to execute or high-risk, and evaluates it to allow when judged safe and to deny when judged high-risk. A call the server cannot reach a judgement on evaluates to ask, or for some causes to deny, for example when the organization is out of credits or has reached a spend limit.

                    - `BetaManagedAgentsGrepToolConfig object`

                      Configuration for the grep tool.

                      - `type: "grep"`

                      - `enabled: boolean`

                      - `name: "grep"`

                      - `permission_policy: BetaManagedAgentsAlwaysAllowPolicy or BetaManagedAgentsAlwaysAskPolicy or BetaManagedAgentsAutoPolicy`

                        Permission policy for tool execution.

                        - `BetaManagedAgentsAlwaysAllowPolicy object`

                          Tool calls are automatically approved without user confirmation.

                        - `BetaManagedAgentsAlwaysAskPolicy object`

                          Tool calls require user confirmation before execution.

                        - `BetaManagedAgentsAutoPolicy object`

                          The server decides each tool call individually: it judges, from the tool, its input, and the session content so far, whether the call is safe to execute or high-risk, and evaluates it to allow when judged safe and to deny when judged high-risk. A call the server cannot reach a judgement on evaluates to ask, or for some causes to deny, for example when the organization is out of credits or has reached a spend limit.

                    - `BetaManagedAgentsWebFetchToolConfig object`

                      Configuration for the web_fetch tool.

                      - `type: "web_fetch"`

                      - `enabled: boolean`

                      - `name: "web_fetch"`

                      - `permission_policy: BetaManagedAgentsAlwaysAllowPolicy or BetaManagedAgentsAlwaysAskPolicy or BetaManagedAgentsAutoPolicy`

                        Permission policy for tool execution.

                        - `BetaManagedAgentsAlwaysAllowPolicy object`

                          Tool calls are automatically approved without user confirmation.

                        - `BetaManagedAgentsAlwaysAskPolicy object`

                          Tool calls require user confirmation before execution.

                        - `BetaManagedAgentsAutoPolicy object`

                          The server decides each tool call individually: it judges, from the tool, its input, and the session content so far, whether the call is safe to execute or high-risk, and evaluates it to allow when judged safe and to deny when judged high-risk. A call the server cannot reach a judgement on evaluates to ask, or for some causes to deny, for example when the organization is out of credits or has reached a spend limit.

                      - `url_sources: BetaManagedAgentsWebFetchURLSources or null`

                        Which sources contribute URLs the tool may fetch, always in the object form. Null when not set, which allows every source.

                        - `client_tool_results: BetaManagedAgentsWebFetchURLSourceToolFilter or null`

                          Which custom tools' results contribute URLs that may be fetched. Null when not set, which allows every custom tool's results.

                          - `BetaManagedAgentsWebFetchURLSourceAll object`

                            Every URL from this source may be fetched. This is the default.

                            - `type: "all"`

                          - `BetaManagedAgentsWebFetchURLSourceNone object`

                            This source contributes no URLs that may be fetched.

                            - `type: "none"`

                          - `BetaManagedAgentsWebFetchURLSourceOnly object`

                            Only the named tools' results contribute URLs that may be fetched.

                            - `type: "only"`

                            - `tools: array of BetaManagedAgentsWebFetchURLSourceToolReference`

                              The tools whose results contribute. Between 1 and 128 entries, each with a different name. An empty list is rejected; use "none" to allow no tool's results.

                              - `type: "tool_reference"`

                                Must be "tool_reference".

                              - `name: string`

                                Name of the tool. Compared exactly, so upper and lower case letters are different.

                                minLength: 1, maxLength: 128

                          - `BetaManagedAgentsWebFetchURLSourceExcept object`

                            Every tool's results contribute URLs that may be fetched, except the named tools' results.

                            - `type: "except"`

                            - `tools: array of BetaManagedAgentsWebFetchURLSourceToolReference`

                              The tools whose results do not contribute. Between 1 and 128 entries, each with a different name. An empty list is rejected; use "all" to leave out no tool's results.

                              - `type: "tool_reference"`

                                Must be "tool_reference".

                              - `name: string`

                                Name of the tool. Compared exactly, so upper and lower case letters are different.

                                minLength: 1, maxLength: 128

                        - `server_tool_results: BetaManagedAgentsWebFetchURLSourceToolFilter or null`

                          Which of the web_search and web_fetch tools' results contribute URLs that may be fetched. Null when not set, which allows both.

                        - `user_input: BetaManagedAgentsWebFetchURLSourceUserInput or null`

                          Whether URLs in the text of user messages may be fetched. Null when not set, which allows them.

                          - `BetaManagedAgentsWebFetchURLSourceAll object`

                            Every URL from this source may be fetched. This is the default.

                          - `BetaManagedAgentsWebFetchURLSourceNone object`

                            This source contributes no URLs that may be fetched.

                      - `allowed_domains: optional array of string`

                      - `blocked_domains: optional array of string`

                      - `max_content_tokens: optional number or null`

                        format: int32

                    - `BetaManagedAgentsWebSearchToolConfig object`

                      Configuration for the web_search tool.

                      - `type: "web_search"`

                      - `enabled: boolean`

                      - `name: "web_search"`

                      - `permission_policy: BetaManagedAgentsAlwaysAllowPolicy or BetaManagedAgentsAlwaysAskPolicy or BetaManagedAgentsAutoPolicy`

                        Permission policy for tool execution.

                        - `BetaManagedAgentsAlwaysAllowPolicy object`

                          Tool calls are automatically approved without user confirmation.

                        - `BetaManagedAgentsAlwaysAskPolicy object`

                          Tool calls require user confirmation before execution.

                        - `BetaManagedAgentsAutoPolicy object`

                          The server decides each tool call individually: it judges, from the tool, its input, and the session content so far, whether the call is safe to execute or high-risk, and evaluates it to allow when judged safe and to deny when judged high-risk. A call the server cannot reach a judgement on evaluates to ask, or for some causes to deny, for example when the organization is out of credits or has reached a spend limit.

                      - `allowed_domains: optional array of string`

                      - `blocked_domains: optional array of string`

                      - `user_location: optional BetaManagedAgentsUserLocation or null`

                        Approximate user location for search result localization.

                        - `type: "approximate"`

                          Location precision. Only "approximate" is supported.

                        - `city: optional string or null`

                          City name.

                          minLength: 1, maxLength: 255

                        - `country: optional string or null`

                          Two-letter ISO 3166-1 country code, uppercase.

                          pattern: ^[A-Z]{2}$

                        - `region: optional string or null`

                          Region or state name.

                          minLength: 1, maxLength: 255

                        - `timezone: optional string or null`

                          IANA timezone identifier, e.g. "America/Los_Angeles".

                          minLength: 1, maxLength: 255

                  - `default_config: BetaManagedAgentsAgentToolsetDefaultConfig`

                    Resolved default configuration for agent tools.

                    - `enabled: boolean`

                    - `permission_policy: BetaManagedAgentsAlwaysAllowPolicy or BetaManagedAgentsAlwaysAskPolicy or BetaManagedAgentsAutoPolicy`

                      Permission policy for tool execution.

                      - `BetaManagedAgentsAlwaysAllowPolicy object`

                        Tool calls are automatically approved without user confirmation.

                      - `BetaManagedAgentsAlwaysAskPolicy object`

                        Tool calls require user confirmation before execution.

                      - `BetaManagedAgentsAutoPolicy object`

                        The server decides each tool call individually: it judges, from the tool, its input, and the session content so far, whether the call is safe to execute or high-risk, and evaluates it to allow when judged safe and to deny when judged high-risk. A call the server cannot reach a judgement on evaluates to ask, or for some causes to deny, for example when the organization is out of credits or has reached a spend limit.

                - `BetaManagedAgentsMCPToolset object`

                  - `type: "mcp_toolset"`

                  - `configs: array of BetaManagedAgentsMCPToolConfig`

                    - `enabled: boolean`

                    - `name: string`

                    - `permission_policy: BetaManagedAgentsAlwaysAllowPolicy or BetaManagedAgentsAlwaysAskPolicy or BetaManagedAgentsAutoPolicy`

                      Permission policy for tool execution.

                      - `BetaManagedAgentsAlwaysAllowPolicy object`

                        Tool calls are automatically approved without user confirmation.

                      - `BetaManagedAgentsAlwaysAskPolicy object`

                        Tool calls require user confirmation before execution.

                      - `BetaManagedAgentsAutoPolicy object`

                        The server decides each tool call individually: it judges, from the tool, its input, and the session content so far, whether the call is safe to execute or high-risk, and evaluates it to allow when judged safe and to deny when judged high-risk. A call the server cannot reach a judgement on evaluates to ask, or for some causes to deny, for example when the organization is out of credits or has reached a spend limit.

                  - `default_config: BetaManagedAgentsMCPToolsetDefaultConfig`

                    Resolved default configuration for all tools from an MCP server.

                    - `enabled: boolean`

                    - `permission_policy: BetaManagedAgentsAlwaysAllowPolicy or BetaManagedAgentsAlwaysAskPolicy or BetaManagedAgentsAutoPolicy`

                      Permission policy for tool execution.

                      - `BetaManagedAgentsAlwaysAllowPolicy object`

                        Tool calls are automatically approved without user confirmation.

                      - `BetaManagedAgentsAlwaysAskPolicy object`

                        Tool calls require user confirmation before execution.

                      - `BetaManagedAgentsAutoPolicy object`

                        The server decides each tool call individually: it judges, from the tool, its input, and the session content so far, whether the call is safe to execute or high-risk, and evaluates it to allow when judged safe and to deny when judged high-risk. A call the server cannot reach a judgement on evaluates to ask, or for some causes to deny, for example when the organization is out of credits or has reached a spend limit.

                  - `mcp_server_name: string`

                - `BetaManagedAgentsCustomTool object`

                  A custom tool as returned in API responses.

                  - `type: "custom"`

                  - `description: string`

                  - `input_schema: BetaManagedAgentsCustomToolInputSchema`

                    JSON Schema for custom tool input parameters.

                    - `type: "object"`

                    - `properties: optional map[unknown] or null`

                    - `required: optional array of string or null`

                  - `name: string`

                  - `permission_policy: optional BetaManagedAgentsAlwaysAllowPolicy or BetaManagedAgentsAlwaysAskPolicy or BetaManagedAgentsAutoPolicy`

                    Permission policy for this tool. Can be absent when none was set, which means always_allow.

                    - `BetaManagedAgentsAlwaysAllowPolicy object`

                      Tool calls are automatically approved without user confirmation.

                    - `BetaManagedAgentsAlwaysAskPolicy object`

                      Tool calls require user confirmation before execution.

                    - `BetaManagedAgentsAutoPolicy object`

                      The server decides each tool call individually: it judges, from the tool, its input, and the session content so far, whether the call is safe to execute or high-risk, and evaluates it to allow when judged safe and to deny when judged high-risk. A call the server cannot reach a judgement on evaluates to ask, or for some causes to deny, for example when the organization is out of credits or has reached a spend limit.

              - `version: number`

                format: int32

            - `BetaManagedAgentsAdvisor object`

              Platform advisor roster entry: a model the session's primary thread may consult mid-turn.

              - `type: "advisor"`

              - `model: string`

                The advisor model id.

        - `BetaManagedAgentsSessionMultiagent20261001 object`

          Resolved multiagent configuration with three members, as copied to the `session` at creation.

          - `type: "multiagent_20261001"`

          - `advisor: BetaManagedAgentsMultiagentAdvisor`

            Whether the session's primary thread can consult an advisor model.

            - `BetaManagedAgentsMultiagentAdvisorEnabled object`

              The session's primary thread can consult `model` mid-turn.

              - `type: "enabled"`

              - `model: string`

                The advisor model id.

            - `BetaManagedAgentsMultiagentAdvisorDisabled object`

              The agent has no advisor.

              - `type: "disabled"`

          - `subagents: BetaManagedAgentsSessionMultiagentSubagents`

            Whether the agent can spawn session threads.

            - `BetaManagedAgentsSessionMultiagentSubagentsEnabled object`

              The agent can spawn session threads.

              - `type: "enabled"`

              - `inline_agents: BetaManagedAgentsMultiagentInlineAgents`

                Whether the agent can define inline agents, which are not saved, when it spawns session threads.

                - `BetaManagedAgentsMultiagentInlineAgentsEnabled object`

                  The agent can define inline agents.

                  - `type: "enabled"`

                - `BetaManagedAgentsMultiagentInlineAgentsDisabled object`

                  The agent cannot define inline agents.

                  - `type: "disabled"`

              - `predefined_agents: array of BetaManagedAgentsSessionThreadAgent`

                Full `agent` definitions of the predefined agents, which are saved agents that this agent can spawn as session threads.

                - `type: "agent"`

                - `id: string`

                - `description: string or null`

                - `execution_identity: BetaManagedAgentsExecutionIdentity`

                  Execution principal snapshotted from the agent at session creation. Always present; `{"type": "service_account"}` when runs carry no customer-named principal.

                - `mcp_servers: array of BetaManagedAgentsMCPServerURLDefinition`

                - `model: BetaManagedAgentsModelConfig`

                  Model identifier and configuration.

                - `name: string`

                - `skills: array of BetaManagedAgentsAnthropicSkill or BetaManagedAgentsCustomSkill`

                - `system: string or null`

                - `tools: array of BetaManagedAgentsAgentToolset20260401 or BetaManagedAgentsMCPToolset or BetaManagedAgentsCustomTool`

                - `version: number`

                  format: int32

            - `BetaManagedAgentsMultiagentSubagentsDisabled object`

              The agent cannot spawn session threads.

              - `type: "disabled"`

          - `workflows: BetaManagedAgentsSessionMultiagentWorkflows`

            Whether the agent can start workflow runs.

            - `BetaManagedAgentsSessionMultiagentWorkflowsEnabled object`

              The agent can start workflow runs.

              - `type: "enabled"`

              - `inline_agents: BetaManagedAgentsMultiagentInlineAgents`

                Whether a run's plan can define inline agents, which are not saved.

              - `predefined_agents: array of BetaManagedAgentsSessionThreadAgent`

                Full `agent` definitions of the predefined agents, which are saved agents that a run's plan can use.

                - `type: "agent"`

                - `id: string`

                - `description: string or null`

                - `execution_identity: BetaManagedAgentsExecutionIdentity`

                  Execution principal snapshotted from the agent at session creation. Always present; `{"type": "service_account"}` when runs carry no customer-named principal.

                - `mcp_servers: array of BetaManagedAgentsMCPServerURLDefinition`

                - `model: BetaManagedAgentsModelConfig`

                  Model identifier and configuration.

                - `name: string`

                - `skills: array of BetaManagedAgentsAnthropicSkill or BetaManagedAgentsCustomSkill`

                - `system: string or null`

                - `tools: array of BetaManagedAgentsAgentToolset20260401 or BetaManagedAgentsMCPToolset or BetaManagedAgentsCustomTool`

                - `version: number`

                  format: int32

            - `BetaManagedAgentsMultiagentWorkflowsDisabled object`

              The agent cannot start workflow runs.

              - `type: "disabled"`

      - `name: string`

      - `skills: array of BetaManagedAgentsAnthropicSkill or BetaManagedAgentsCustomSkill`

        - `BetaManagedAgentsAnthropicSkill object`

          A resolved Anthropic-managed skill.

        - `BetaManagedAgentsCustomSkill object`

          A resolved user-created custom skill.

      - `system: string or null`

      - `tools: array of BetaManagedAgentsAgentToolset20260401 or BetaManagedAgentsMCPToolset or BetaManagedAgentsCustomTool`

        - `BetaManagedAgentsAgentToolset20260401 object`

        - `BetaManagedAgentsMCPToolset object`

        - `BetaManagedAgentsCustomTool object`

          A custom tool as returned in API responses.

      - `version: number`

        format: int32

    - `budget: optional BetaManagedAgentsBudgetLimit or null`

      The session's budget after the update: the new budget when set or replaced, or null when the update removed it. Present only when the update changed the budget.

      - `type: "limit"`

      - `max_list_cost: BetaMonetaryAmount`

        Maximum list cost the session may accrue. List price is used regardless of any negotiated discount, so the cap fires at or before the actual charge.

        - `amount: string`

          Amount in minor units of the currency, as an integer decimal string with no leading zeros: "2500" is $25.00 and "50" is fifty cents. A string rather than a number so no float rounding is ever applied.

          maxLength: 19, pattern: ^(0|[1-9]\d*)$

        - `currency: BetaCurrency`

          Uppercase ISO-4217 currency code. `USD` is the only currency currently supported; the accepted set is closed and grows only when a new currency is priced.

    - `metadata: optional map[string]`

      The session's full metadata bag after the update. Present when the update set non-empty metadata; absent when metadata was unchanged or cleared to empty.

    - `title: optional string or null`

      The session's new title. Present only when the update changed it.

  - `BetaManagedAgentsStartEvent object`

    Opens a preview of a buffered event. Carries the previewed event's type and id only. Followed by zero or more event_delta events with the same event id, normally concluded by the buffered event carrying that id. If the producing model request ends without that event (an error or interrupt mid-stream), its terminal span.model_request_end closes the preview. Only sent on stream connections that opt in via event_deltas; never appears in event history.

    - `type: "event_start"`

    - `event: BetaManagedAgentsStartEventPreview`

      The previewed event's type and id. The event type determines which delta types the preview's event_delta events carry: agent.message events stream content_delta fragments; agent.thinking previews are start-only — no deltas follow, and the buffered agent.thinking with the same id concludes them.

      - `BetaManagedAgentsAgentMessagePreview object`

        - `type: "agent.message"`

        - `id: string`

          The id the buffered agent.message will carry if it is emitted. Matches the event_id on this preview's event_delta events.

      - `BetaManagedAgentsAgentThinkingPreview object`

        - `type: "agent.thinking"`

        - `id: string`

          The id the buffered agent.thinking will carry if it is emitted. Start-only — no event_delta events follow.

  - `BetaManagedAgentsDeltaEvent object`

    An incremental update to an event that is still being streamed. Deltas are best-effort and may stop early; when the buffered event with id == event_id is produced it carries the complete content. A model request that ends early (an error or interrupt) produces no buffered event — its terminal span.model_request_end closes the preview. Only sent on stream connections that opt in via event_deltas; never appears in event history.

    - `type: "event_delta"`

    - `delta: BetaManagedAgentsDeltaContent`

      One fragment of the previewed event. The delta type is named for the previewed event's field it streams into: agent.message events stream content_delta fragments, each a partial element of the content array.

      - `type: "content_delta"`

      - `content: BetaManagedAgentsTextBlock`

        A partial element of the content array at index, typed like the element itself — the same shape the buffered agent.message carries in content.

      - `index: optional number`

        Which entry in the previewed event's content array this fragment lands in. Insert content as that entry when the index is new; append to the existing entry otherwise.

    - `event_id: string`

      The id of the event being previewed. Matches event.id on the corresponding event_start and the buffered event that reconciles the preview.

  - `BetaManagedAgentsSystemMessageEvent object`

    A mid-conversation system message event. Carries system-role content that is appended to the session as a `role: "system"` turn.

    - `type: "system.message"`

    - `id: string`

      Unique identifier for this event.

    - `content: array of BetaManagedAgentsSystemContentBlock`

      System content blocks. Text-only.

      - `type: "text"`

      - `text: string`

        The text content.

        minLength: 1

    - `processed_at: optional string or null`

      Timestamp when this system message was processed.

      format: date-time

  - `BetaManagedAgentsSessionUsageEvent object`

    Periodic snapshot of the session's cumulative usage and tracked list cost.

    - `type: "session.usage"`

    - `id: string`

      Unique identifier for this event.

    - `processed_at: string`

      Timestamp when the snapshot was taken.

      format: date-time

    - `usage: BetaManagedAgentsSessionUsageSnapshot`

      The session's cumulative usage at the snapshot time.

      - `active_seconds: optional number`

        Cumulative time in seconds during which the session had at least one thread in running status. Overlapping activity from concurrent threads is counted once. This is the duration the session's runtime cost is priced on.

        format: double

      - `cache_creation: optional BetaManagedAgentsCacheCreationUsage`

        Tokens used to create prompt cache entries, broken down by cache TTL.

        - `ephemeral_1h_input_tokens: optional number`

          Tokens used to create 1-hour ephemeral cache entries.

          format: int64

        - `ephemeral_5m_input_tokens: optional number`

          Tokens used to create 5-minute ephemeral cache entries.

          format: int64

      - `cache_read_input_tokens: optional number`

        Total tokens read from prompt cache.

        format: int64

      - `input_tokens: optional number`

        Total input tokens consumed across all turns.

        format: int64

      - `list_cost: optional BetaMonetaryAmount`

        Cumulative list cost of the session across all turns, priced at public list rates.

      - `output_tokens: optional number`

        Total output tokens generated across all turns.

        format: int64

      - `server_tool_use: optional BetaManagedAgentsServerToolUsage`

        Cumulative server-executed tool usage across all turns.

        - `web_fetch_requests: optional number`

          Number of server-executed web fetch requests.

          format: int32

        - `web_search_requests: optional number`

          Number of server-executed web search requests.

          format: int32

    - `budget: optional BetaManagedAgentsBudgetLimit or null`

      The session's configured budget at the snapshot time, or null when the session has no budget.

  - `BetaManagedAgentsWorkflowRunCreatedEvent object`

    A workflow run was created. A workflow run is background work that the session's agent starts. Emitted once per run, before the run's other `workflow_run.*` events.

    - `type: "workflow_run.created"`

    - `id: string`

      Unique identifier for this event.

    - `description: string or null`

      Description that the agent gave the run, passed on as written, or `null` if it gave none.

    - `name: string`

      Name that the agent gave the run, passed on as written, or a name that the server assigned.

    - `phases: array of BetaManagedAgentsWorkflowRunPhase`

      The phases that the run's plan declares, in the plan's order. Can be empty.

      - `id: string`

        Unique identifier for the phase.

      - `description: string or null`

        Description that the agent gave the phase, passed on as written, or `null` if it gave none.

      - `name: string`

        Name that the agent gave the phase, passed on as written.

    - `processed_at: string`

      Timestamp when this event was processed.

      format: date-time

    - `workflow_run_id: string`

      Identifier of the run. The same value is on all of the run's `workflow_run.*` events.

  - `BetaManagedAgentsWorkflowRunStatusEndedEvent object`

    A workflow run ended. Emitted once per run, as the last of the run's `workflow_run.*` events.

    - `type: "workflow_run.status_ended"`

    - `id: string`

      Unique identifier for this event.

    - `processed_at: string`

      Timestamp when this event was processed.

      format: date-time

    - `result: BetaManagedAgentsWorkflowRunResult`

      How the run ended.

      - `BetaManagedAgentsWorkflowRunResultCompleted object`

        The run's plan, a program that the agent wrote, finished. This does not say whether the work succeeded.

        - `type: "completed"`

      - `BetaManagedAgentsWorkflowRunResultErrorObject object`

        The run failed or reached its time limit.

        - `type: "error"`

        - `error: BetaManagedAgentsWorkflowRunErrorObject`

          Why the run did not finish.

          - `BetaManagedAgentsTimeoutWorkflowRunErrorObject object`

            The run reached its time limit.

            - `type: "timeout_error"`

            - `message: string`

              Short explanation written by the server. It never contains content from the run or its agents.

          - `BetaManagedAgentsProgramWorkflowRunErrorObject object`

            The plan, a program that the agent wrote, failed, or the server refused it.

            - `type: "program_error"`

            - `message: string`

              Short explanation written by the server. It never contains content from the run or its agents.

          - `BetaManagedAgentsUnknownWorkflowRunErrorObject object`

            A failure that has no type of its own.

            - `type: "unknown_error"`

            - `message: string`

              Short explanation written by the server. It never contains content from the run or its agents.

          - `BetaManagedAgentsThreadLimitWorkflowRunErrorObject object`

            The run exceeded the limit on the number of threads that a run can create.

            - `type: "thread_limit_error"`

            - `message: string`

              Short explanation written by the server. It never contains content from the run or its agents.

          - `BetaManagedAgentsMaxWorkflowRunsWorkflowRunErrorObject object`

            No run was created, because the session was at its limit of open workflow runs, which are runs that have not ended. Only `workflow_run.error` carries this type.

            - `type: "max_workflow_runs_error"`

            - `message: string`

              Short explanation written by the server. It never contains content from the run or its agents.

      - `BetaManagedAgentsWorkflowRunResultStopped object`

        The agent stopped the run.

        - `type: "stopped"`

    - `workflow_run_id: string`

      Identifier of the run. The same value is on all of the run's `workflow_run.*` events.

  - `BetaManagedAgentsWorkflowRunPhaseStartedEvent object`

    A workflow run's plan entered a phase.

    - `type: "workflow_run.phase_started"`

    - `id: string`

      Unique identifier for this event.

    - `processed_at: string`

      Timestamp when this event was processed.

      format: date-time

    - `workflow_run_id: string`

      Identifier of the run. The same value is on all of the run's `workflow_run.*` events.

    - `workflow_run_phase_id: string`

      Identifier of the phase, as in `phases` on the run's `workflow_run.created` event.

  - `BetaManagedAgentsWorkflowRunPhaseEndedEvent object`

    A workflow run's plan left a phase, or the run's end closed it. Emitted once for every `workflow_run.phase_started` event, before the run's `workflow_run.status_ended` event. The event does not say whether the plan finished the phase's work, or why it left.

    - `type: "workflow_run.phase_ended"`

    - `id: string`

      Unique identifier for this event.

    - `phase_started_id: string`

      Identifier of the `workflow_run.phase_started` event that opened the phase.

    - `processed_at: string`

      Timestamp when this event was processed.

      format: date-time

    - `workflow_run_id: string`

      Identifier of the run. The same value is on all of the run's `workflow_run.*` events.

    - `workflow_run_phase_id: string`

      Identifier of the phase, as in `phases` on the run's `workflow_run.created` event.

  - `BetaManagedAgentsWorkflowRunStatusRunningEvent object`

    A workflow run is running. Emitted when the run starts to execute, and each time it resumes after being idle. A run that starts idle emits `workflow_run.status_idle` first.

    - `type: "workflow_run.status_running"`

    - `id: string`

      Unique identifier for this event.

    - `processed_at: string`

      Timestamp when this event was processed.

      format: date-time

    - `workflow_run_id: string`

      Identifier of the run. The same value is on all of the run's `workflow_run.*` events.

  - `BetaManagedAgentsWorkflowRunStatusIdleEvent object`

    A workflow run is idle. Emitted each time the run goes idle, whatever the cause. If the run ends while idle, no `workflow_run.status_running` comes between this event and its `workflow_run.status_ended`.

    - `type: "workflow_run.status_idle"`

    - `id: string`

      Unique identifier for this event.

    - `processed_at: string`

      Timestamp when this event was processed.

      format: date-time

    - `workflow_run_id: string`

      Identifier of the run. The same value is on all of the run's `workflow_run.*` events.

  - `BetaManagedAgentsWorkflowRunErrorEvent object`

    A workflow run met an error, or an error kept a run from being created. A run that ends with a `result.type` of `error` emits this event before its `workflow_run.status_ended`, with the same `error`.

    - `type: "workflow_run.error"`

    - `id: string`

      Unique identifier for this event.

    - `error: BetaManagedAgentsWorkflowRunErrorObject`

      Why the run did not finish, or was not created.

    - `processed_at: string`

      Timestamp when this event was processed.

      format: date-time

    - `workflow_run_id: string or null`

      Identifier of the run that met the error, or `null` when the error kept a run from being created.

### Example

```bash
curl https://api.anthropic.com/v1/sessions/$SESSION_ID/events/stream \
    -H 'anthropic-version: 2026-10-21' \
    -H 'anthropic-beta: managed-agents-2026-04-01' \
    -H "Authorization: Bearer $ANTHROPIC_API_KEY"
```

#### Response (200)

```json
{
  "id": "sevt_011CZkZGPp1iBcp4kaQSihUm",
  "content": [
    {
      "text": "Where is my order #1234?",
      "type": "text"
    }
  ],
  "type": "user.message",
  "processed_at": "2026-03-15T10:00:00Z"
}
```

### Example (Claude Platform on AWS)

```bash
curl https://aws-external-anthropic.$AWS_REGION.api.aws/v1/sessions/$SESSION_ID/events/stream \
    -H 'anthropic-version: 2026-10-21' \
    -H 'anthropic-beta: managed-agents-2026-04-01' \
    --aws-sigv4 "aws:amz:$AWS_REGION:aws-external-anthropic" \
    --user "$AWS_ACCESS_KEY_ID:$AWS_SECRET_ACCESS_KEY" \
    -H "x-amz-security-token: $AWS_SESSION_TOKEN" \
    -H "anthropic-workspace-id: $ANTHROPIC_AWS_WORKSPACE_ID"
```

### Example (Google Cloud, Anthropic managed)

```bash
curl https://claude.googleapis.com/v1/projects/$ANTHROPIC_GOOGLE_CLOUD_PROJECT/locations/global/workspaces/$ANTHROPIC_GOOGLE_CLOUD_WORKSPACE_ID/invoke/v1/sessions/$SESSION_ID/events/stream \
    -H 'anthropic-version: 2026-10-21' \
    -H 'anthropic-beta: managed-agents-2026-04-01' \
    -H "Authorization: Bearer $(gcloud auth application-default print-access-token)"
```

## Domain types

### Beta Managed Agents Agent Auto Evaluated Permission

- `BetaManagedAgentsAgentAutoEvaluatedPermission = BetaManagedAgentsAgentAutoEvaluatedPermissionAllow or BetaManagedAgentsAgentAutoEvaluatedPermissionAsk or BetaManagedAgentsAgentAutoEvaluatedPermissionDeny`

  The server's per-invocation judgement under the auto permission policy. Its type always equals the event's top-level evaluated_permission. Open union: clients must tolerate unknown variants.

  - `BetaManagedAgentsAgentAutoEvaluatedPermissionAllow object`

    The server judged the invocation safe to execute without client approval.

    - `type: "allow"`

  - `BetaManagedAgentsAgentAutoEvaluatedPermissionAsk object`

    The server reached no judgement; the invocation is held for client approval.

    - `type: "ask"`

    - `reason_code: string`

      The judgement's grounds in registry-bound terms, for client branching and audit rather than end-user display. Open registry; currently "indeterminate" (no judgement was reached). Clients must tolerate values outside this set.

      maxLength: 64

  - `BetaManagedAgentsAgentAutoEvaluatedPermissionDeny object`

    The server judged the invocation high-risk, or reached no judgement and did not hold it for client approval (for example, because the organization is out of credits or has reached a spend limit): it is not executed, and an error tool result is appended in its place.

    - `type: "deny"`

    - `reason_code: string`

      The judgement's grounds in registry-bound terms. Open registry; currently "high_risk" (judged high-risk; the call does not run) and "indeterminate" (no judgement was reached; the call does not run). Clients must tolerate values outside this set.

      maxLength: 64

### Beta Managed Agents Agent Auto Evaluated Permission Allow

- `BetaManagedAgentsAgentAutoEvaluatedPermissionAllow object`

  The server judged the invocation safe to execute without client approval.

  - `type: "allow"`

### Beta Managed Agents Agent Auto Evaluated Permission Ask

- `BetaManagedAgentsAgentAutoEvaluatedPermissionAsk object`

  The server reached no judgement; the invocation is held for client approval.

  - `type: "ask"`

  - `reason_code: string`

    The judgement's grounds in registry-bound terms, for client branching and audit rather than end-user display. Open registry; currently "indeterminate" (no judgement was reached). Clients must tolerate values outside this set.

    maxLength: 64

### Beta Managed Agents Agent Auto Evaluated Permission Deny

- `BetaManagedAgentsAgentAutoEvaluatedPermissionDeny object`

  The server judged the invocation high-risk, or reached no judgement and did not hold it for client approval (for example, because the organization is out of credits or has reached a spend limit): it is not executed, and an error tool result is appended in its place.

  - `type: "deny"`

  - `reason_code: string`

    The judgement's grounds in registry-bound terms. Open registry; currently "high_risk" (judged high-risk; the call does not run) and "indeterminate" (no judgement was reached; the call does not run). Clients must tolerate values outside this set.

    maxLength: 64

### Beta Managed Agents Agent Custom Tool Use Event

- `BetaManagedAgentsAgentCustomToolUseEvent object`

  Event emitted when the agent calls a custom tool. When `evaluated_permission` is present, act on it as soon as this event arrives, without waiting for `session.status_idle`: on `allow`, run the tool and send `user.custom_tool_result`; on `ask`, send `user.tool_confirmation`; on `deny`, do not run the tool. The session stays `running` while it has other work to do, so an idle event for this call can come much later, or never. When `evaluated_permission` is absent, no decision is shown and the server may have refused the call: run it only once a `session.status_idle` lists its id in `stop_reason.event_ids`, even if that takes a long time or never happens. In either case, the server can close a call before the client answers it, for example at an interrupt: a result for this event's id that the client did not send then appears on the thread that made the call. The call is then over: do not start the tool, stop it if it is running, and send nothing more for this id.

  - `type: "agent.custom_tool_use"`

  - `id: string`

    Unique identifier for this event.

  - `input: map[unknown]`

    Input parameters for the tool call.

  - `name: string`

    Name of the custom tool being called.

  - `processed_at: string`

    Timestamp when this tool use was processed.

    format: date-time

  - `evaluated_permission: optional BetaManagedAgentsAgentEvaluatedPermission`

    The server's permission decision for this call. allow: the call waits for the client to run the tool and send `user.custom_tool_result`. ask: the call waits for a `user.tool_confirmation` naming this event's id; if the client allows the call, it then runs the tool and sends `user.custom_tool_result` for the same id, and no new `agent.custom_tool_use` event comes for it. deny: the call is not for the client to run; the server closes it with an error result itself, and any result the client sends for this id has no effect. Can be absent, for example on events recorded before custom tools carried a permission policy. An absent value is not a decision, and the server may have refused the call: run such a call only once a `session.status_idle` lists its id in `stop_reason.event_ids`. If `evaluated_permission` is present, do not wait for an idle event.

    - `"allow"`

    - `"ask"`

    - `"deny"`

  - `evaluation: optional BetaManagedAgentsAgentToolEvaluation`

    Which resolved permission_policy produced evaluated_permission: always_allow, always_ask, or auto (with the server's per-invocation judgement). Absent when evaluated_permission is absent, and when the server refused the call before any policy applied (for example, the tool was removed from the session); such a refusal has evaluated_permission deny.

    - `BetaManagedAgentsAgentToolEvaluationAlwaysAllow object`

      The resolved permission_policy was always_allow; accompanies evaluated_permission "allow".

      - `type: "always_allow"`

    - `BetaManagedAgentsAgentToolEvaluationAlwaysAsk object`

      The resolved permission_policy was always_ask; accompanies evaluated_permission "ask".

      - `type: "always_ask"`

    - `BetaManagedAgentsAgentToolEvaluationAuto object`

      The resolved permission_policy was auto: the server judged this invocation individually.

      - `type: "auto"`

      - `evaluated_permission: BetaManagedAgentsAgentAutoEvaluatedPermission`

        The server's judgement for this invocation.

        - `BetaManagedAgentsAgentAutoEvaluatedPermissionAllow object`

          The server judged the invocation safe to execute without client approval.

          - `type: "allow"`

        - `BetaManagedAgentsAgentAutoEvaluatedPermissionAsk object`

          The server reached no judgement; the invocation is held for client approval.

          - `type: "ask"`

          - `reason_code: string`

            The judgement's grounds in registry-bound terms, for client branching and audit rather than end-user display. Open registry; currently "indeterminate" (no judgement was reached). Clients must tolerate values outside this set.

            maxLength: 64

        - `BetaManagedAgentsAgentAutoEvaluatedPermissionDeny object`

          The server judged the invocation high-risk, or reached no judgement and did not hold it for client approval (for example, because the organization is out of credits or has reached a spend limit): it is not executed, and an error tool result is appended in its place.

          - `type: "deny"`

          - `reason_code: string`

            The judgement's grounds in registry-bound terms. Open registry; currently "high_risk" (judged high-risk; the call does not run) and "indeterminate" (no judgement was reached; the call does not run). Clients must tolerate values outside this set.

            maxLength: 64

  - `session_thread_id: optional string or null`

    When set, this event was cross-posted from a subagent's thread to surface its custom tool use on the primary thread's stream. Empty on the thread's own events. Informational only: the server routes the matching `user.custom_tool_result` by `custom_tool_use_id`, so clients do not send it back.

### Beta Managed Agents Agent Evaluated Permission

- `BetaManagedAgentsAgentEvaluatedPermission = "allow" or "ask" or "deny"`

  - `"allow"`

  - `"ask"`

  - `"deny"`

### Beta Managed Agents Agent MCP Tool Result Event

- `BetaManagedAgentsAgentMCPToolResultEvent object`

  Event representing the result of an MCP tool execution.

  - `type: "agent.mcp_tool_result"`

  - `id: string`

    Unique identifier for this event.

  - `mcp_tool_use_id: string`

    The id of the `agent.mcp_tool_use` event this result corresponds to.

  - `processed_at: string`

    Timestamp when this event was processed.

    format: date-time

  - `content: optional array of BetaManagedAgentsTextBlock or BetaManagedAgentsImageBlock or BetaManagedAgentsDocumentBlock or BetaManagedAgentsSearchResultBlock`

    The result content returned by the tool.

    - `BetaManagedAgentsTextBlock object`

      Regular text content.

      - `type: "text"`

      - `text: string`

        The text content.

        minLength: 1

    - `BetaManagedAgentsImageBlock object`

      Image content specified directly as base64 data or as a reference via a URL.

      - `type: "image"`

      - `source: BetaManagedAgentsBase64ImageSource or BetaManagedAgentsURLImageSource or BetaManagedAgentsFileImageSource`

        The source of the image data.

        - `BetaManagedAgentsBase64ImageSource object`

          Base64-encoded image data.

          - `type: "base64"`

          - `data: string`

            Base64-encoded image data.

            minLength: 1

          - `media_type: string`

            MIME type of the image (e.g., "image/png", "image/jpeg", "image/gif", "image/webp").

            minLength: 1

        - `BetaManagedAgentsURLImageSource object`

          Image referenced by URL.

          - `type: "url"`

          - `url: string`

            URL of the image to fetch.

            minLength: 1

        - `BetaManagedAgentsFileImageSource object`

          Image referenced by file ID.

          - `type: "file"`

          - `file_id: string`

            ID of a previously uploaded file.

            minLength: 1

    - `BetaManagedAgentsDocumentBlock object`

      Document content, either specified directly as base64 data, as text, or as a reference via a URL.

      - `type: "document"`

      - `source: BetaManagedAgentsBase64DocumentSource or BetaManagedAgentsPlainTextDocumentSource or BetaManagedAgentsURLDocumentSource or BetaManagedAgentsFileDocumentSource`

        The source of the document data.

        - `BetaManagedAgentsBase64DocumentSource object`

          Base64-encoded document data.

          - `type: "base64"`

          - `data: string`

            Base64-encoded document data.

            minLength: 1

          - `media_type: string`

            MIME type of the document (e.g., "application/pdf").

            minLength: 1

        - `BetaManagedAgentsPlainTextDocumentSource object`

          Plain text document content.

          - `type: "text"`

          - `data: string`

            The plain text content.

            minLength: 1

          - `media_type: "text/plain"`

            MIME type of the text content. Must be "text/plain".

        - `BetaManagedAgentsURLDocumentSource object`

          Document referenced by URL.

          - `type: "url"`

          - `url: string`

            URL of the document to fetch.

            minLength: 1

        - `BetaManagedAgentsFileDocumentSource object`

          Document referenced by file ID.

          - `type: "file"`

          - `file_id: string`

            ID of a previously uploaded file.

            minLength: 1

      - `context: optional string or null`

        Additional context about the document for the model.

      - `title: optional string or null`

        The title of the document.

    - `BetaManagedAgentsSearchResultBlock object`

      A block containing a web search result.

      - `type: "search_result"`

      - `citations: BetaManagedAgentsSearchResultCitations`

        Citation settings for this search result.

        - `enabled: boolean`

          Whether citations are enabled for this search result.

      - `content: array of BetaManagedAgentsSearchResultContent`

        Array of text content blocks from the search result.

        - `type: "text"`

        - `text: string`

          The text content.

          minLength: 1

      - `source: string`

        The URL source of the search result.

        minLength: 1

      - `title: string`

        The title of the search result.

        minLength: 1

  - `is_error: optional boolean or null`

    Whether the tool execution resulted in an error.

### Beta Managed Agents Agent MCP Tool Use Event

- `BetaManagedAgentsAgentMCPToolUseEvent object`

  Event emitted when the agent invokes a tool provided by an MCP server.

  - `type: "agent.mcp_tool_use"`

  - `id: string`

    Unique identifier for this event.

  - `input: map[unknown]`

    Input parameters for the tool call.

  - `mcp_server_name: string`

    Name of the MCP server providing the tool.

  - `name: string`

    Name of the MCP tool being used.

  - `processed_at: string`

    Timestamp when this event was processed.

    format: date-time

  - `evaluated_permission: optional BetaManagedAgentsAgentEvaluatedPermission`

    The evaluated permission policy for this tool invocation.

    - `"allow"`

    - `"ask"`

    - `"deny"`

  - `evaluation: optional BetaManagedAgentsAgentToolEvaluation`

    Which resolved permission_policy produced evaluated_permission: always_allow, always_ask, or auto (with the server's per-invocation judgement). Absent only when the server refused the call before any policy applied (for example, the named tool is not enabled in the session); such a refusal has evaluated_permission deny. An event recorded before this field existed reads as the arm its evaluated_permission implies (always_allow for allow, always_ask for ask).

    - `BetaManagedAgentsAgentToolEvaluationAlwaysAllow object`

      The resolved permission_policy was always_allow; accompanies evaluated_permission "allow".

      - `type: "always_allow"`

    - `BetaManagedAgentsAgentToolEvaluationAlwaysAsk object`

      The resolved permission_policy was always_ask; accompanies evaluated_permission "ask".

      - `type: "always_ask"`

    - `BetaManagedAgentsAgentToolEvaluationAuto object`

      The resolved permission_policy was auto: the server judged this invocation individually.

      - `type: "auto"`

      - `evaluated_permission: BetaManagedAgentsAgentAutoEvaluatedPermission`

        The server's judgement for this invocation.

        - `BetaManagedAgentsAgentAutoEvaluatedPermissionAllow object`

          The server judged the invocation safe to execute without client approval.

          - `type: "allow"`

        - `BetaManagedAgentsAgentAutoEvaluatedPermissionAsk object`

          The server reached no judgement; the invocation is held for client approval.

          - `type: "ask"`

          - `reason_code: string`

            The judgement's grounds in registry-bound terms, for client branching and audit rather than end-user display. Open registry; currently "indeterminate" (no judgement was reached). Clients must tolerate values outside this set.

            maxLength: 64

        - `BetaManagedAgentsAgentAutoEvaluatedPermissionDeny object`

          The server judged the invocation high-risk, or reached no judgement and did not hold it for client approval (for example, because the organization is out of credits or has reached a spend limit): it is not executed, and an error tool result is appended in its place.

          - `type: "deny"`

          - `reason_code: string`

            The judgement's grounds in registry-bound terms. Open registry; currently "high_risk" (judged high-risk; the call does not run) and "indeterminate" (no judgement was reached; the call does not run). Clients must tolerate values outside this set.

            maxLength: 64

  - `session_thread_id: optional string or null`

    When set, this event was cross-posted from a subagent's thread to surface its permission request on the primary thread's stream. Empty on the thread's own events. Informational only: the server routes the matching `user.tool_confirmation` by `tool_use_id`, so clients do not send it back.

### Beta Managed Agents Agent Message Event

- `BetaManagedAgentsAgentMessageEvent object`

  An agent response event in the session conversation.

  - `type: "agent.message"`

  - `id: string`

    Unique identifier for this event.

  - `content: array of BetaManagedAgentsTextBlock or BetaManagedAgentsRedactedBlock`

    Array of text blocks comprising the agent response.

    - `BetaManagedAgentsTextBlock object`

      Regular text content.

      - `type: "text"`

      - `text: string`

        The text content.

        minLength: 1

    - `BetaManagedAgentsRedactedBlock object`

      Placeholder for content withheld by Anthropic model policy.

      - `type: "redacted"`

  - `processed_at: string`

    Timestamp when this response was generated.

    format: date-time

### Beta Managed Agents Agent Thinking Event

- `BetaManagedAgentsAgentThinkingEvent object`

  Indicates the agent is making forward progress via extended thinking. A progress signal, not a content carrier.

  - `type: "agent.thinking"`

  - `id: string`

    Unique identifier for this event.

  - `processed_at: string`

    Timestamp when this thinking was produced.

    format: date-time

### Beta Managed Agents Agent Thread Context Compacted Event

- `BetaManagedAgentsAgentThreadContextCompactedEvent object`

  Indicates that context compaction (summarization) occurred during the session.

  - `type: "agent.thread_context_compacted"`

  - `id: string`

    Unique identifier for this event.

  - `processed_at: string`

    Timestamp when compaction was processed.

    format: date-time

### Beta Managed Agents Agent Thread Message Received Event

- `BetaManagedAgentsAgentThreadMessageReceivedEvent object`

  Delivery event written to the target thread's input stream when an agent-to-agent message arrives.

  - `type: "agent.thread_message_received"`

  - `id: string`

    Unique identifier for this event.

  - `content: array of BetaManagedAgentsTextBlock or BetaManagedAgentsImageBlock or BetaManagedAgentsDocumentBlock or BetaManagedAgentsRedactedBlock`

    Message content blocks.

    - `BetaManagedAgentsTextBlock object`

      Regular text content.

      - `type: "text"`

      - `text: string`

        The text content.

        minLength: 1

    - `BetaManagedAgentsImageBlock object`

      Image content specified directly as base64 data or as a reference via a URL.

      - `type: "image"`

      - `source: BetaManagedAgentsBase64ImageSource or BetaManagedAgentsURLImageSource or BetaManagedAgentsFileImageSource`

        The source of the image data.

        - `BetaManagedAgentsBase64ImageSource object`

          Base64-encoded image data.

          - `type: "base64"`

          - `data: string`

            Base64-encoded image data.

            minLength: 1

          - `media_type: string`

            MIME type of the image (e.g., "image/png", "image/jpeg", "image/gif", "image/webp").

            minLength: 1

        - `BetaManagedAgentsURLImageSource object`

          Image referenced by URL.

          - `type: "url"`

          - `url: string`

            URL of the image to fetch.

            minLength: 1

        - `BetaManagedAgentsFileImageSource object`

          Image referenced by file ID.

          - `type: "file"`

          - `file_id: string`

            ID of a previously uploaded file.

            minLength: 1

    - `BetaManagedAgentsDocumentBlock object`

      Document content, either specified directly as base64 data, as text, or as a reference via a URL.

      - `type: "document"`

      - `source: BetaManagedAgentsBase64DocumentSource or BetaManagedAgentsPlainTextDocumentSource or BetaManagedAgentsURLDocumentSource or BetaManagedAgentsFileDocumentSource`

        The source of the document data.

        - `BetaManagedAgentsBase64DocumentSource object`

          Base64-encoded document data.

          - `type: "base64"`

          - `data: string`

            Base64-encoded document data.

            minLength: 1

          - `media_type: string`

            MIME type of the document (e.g., "application/pdf").

            minLength: 1

        - `BetaManagedAgentsPlainTextDocumentSource object`

          Plain text document content.

          - `type: "text"`

          - `data: string`

            The plain text content.

            minLength: 1

          - `media_type: "text/plain"`

            MIME type of the text content. Must be "text/plain".

        - `BetaManagedAgentsURLDocumentSource object`

          Document referenced by URL.

          - `type: "url"`

          - `url: string`

            URL of the document to fetch.

            minLength: 1

        - `BetaManagedAgentsFileDocumentSource object`

          Document referenced by file ID.

          - `type: "file"`

          - `file_id: string`

            ID of a previously uploaded file.

            minLength: 1

      - `context: optional string or null`

        Additional context about the document for the model.

      - `title: optional string or null`

        The title of the document.

    - `BetaManagedAgentsRedactedBlock object`

      Placeholder for content withheld by Anthropic model policy.

      - `type: "redacted"`

  - `from_session_thread_id: string`

    Public `sthr_` ID of the thread that sent the message.

  - `processed_at: string`

    Timestamp when the message was received.

    format: date-time

  - `from_agent_name: optional string or null`

    Name of the callable agent this message came from. Absent when received from the primary agent.

### Beta Managed Agents Agent Thread Message Sent Event

- `BetaManagedAgentsAgentThreadMessageSentEvent object`

  Observability event emitted to the sender's output stream when an agent-to-agent message is sent.

  - `type: "agent.thread_message_sent"`

  - `id: string`

    Unique identifier for this event.

  - `content: array of BetaManagedAgentsTextBlock or BetaManagedAgentsImageBlock or BetaManagedAgentsDocumentBlock or BetaManagedAgentsRedactedBlock`

    Message content blocks.

    - `BetaManagedAgentsTextBlock object`

      Regular text content.

      - `type: "text"`

      - `text: string`

        The text content.

        minLength: 1

    - `BetaManagedAgentsImageBlock object`

      Image content specified directly as base64 data or as a reference via a URL.

      - `type: "image"`

      - `source: BetaManagedAgentsBase64ImageSource or BetaManagedAgentsURLImageSource or BetaManagedAgentsFileImageSource`

        The source of the image data.

        - `BetaManagedAgentsBase64ImageSource object`

          Base64-encoded image data.

          - `type: "base64"`

          - `data: string`

            Base64-encoded image data.

            minLength: 1

          - `media_type: string`

            MIME type of the image (e.g., "image/png", "image/jpeg", "image/gif", "image/webp").

            minLength: 1

        - `BetaManagedAgentsURLImageSource object`

          Image referenced by URL.

          - `type: "url"`

          - `url: string`

            URL of the image to fetch.

            minLength: 1

        - `BetaManagedAgentsFileImageSource object`

          Image referenced by file ID.

          - `type: "file"`

          - `file_id: string`

            ID of a previously uploaded file.

            minLength: 1

    - `BetaManagedAgentsDocumentBlock object`

      Document content, either specified directly as base64 data, as text, or as a reference via a URL.

      - `type: "document"`

      - `source: BetaManagedAgentsBase64DocumentSource or BetaManagedAgentsPlainTextDocumentSource or BetaManagedAgentsURLDocumentSource or BetaManagedAgentsFileDocumentSource`

        The source of the document data.

        - `BetaManagedAgentsBase64DocumentSource object`

          Base64-encoded document data.

          - `type: "base64"`

          - `data: string`

            Base64-encoded document data.

            minLength: 1

          - `media_type: string`

            MIME type of the document (e.g., "application/pdf").

            minLength: 1

        - `BetaManagedAgentsPlainTextDocumentSource object`

          Plain text document content.

          - `type: "text"`

          - `data: string`

            The plain text content.

            minLength: 1

          - `media_type: "text/plain"`

            MIME type of the text content. Must be "text/plain".

        - `BetaManagedAgentsURLDocumentSource object`

          Document referenced by URL.

          - `type: "url"`

          - `url: string`

            URL of the document to fetch.

            minLength: 1

        - `BetaManagedAgentsFileDocumentSource object`

          Document referenced by file ID.

          - `type: "file"`

          - `file_id: string`

            ID of a previously uploaded file.

            minLength: 1

      - `context: optional string or null`

        Additional context about the document for the model.

      - `title: optional string or null`

        The title of the document.

    - `BetaManagedAgentsRedactedBlock object`

      Placeholder for content withheld by Anthropic model policy.

      - `type: "redacted"`

  - `processed_at: string`

    Timestamp when the message was sent.

    format: date-time

  - `to_session_thread_id: string`

    Public `sthr_` ID of the thread the message was sent to.

  - `to_agent_name: optional string or null`

    Name of the callable agent this message was sent to. Absent when sent to the primary agent.

### Beta Managed Agents Agent Tool Evaluation

- `BetaManagedAgentsAgentToolEvaluation = BetaManagedAgentsAgentToolEvaluationAlwaysAllow or BetaManagedAgentsAgentToolEvaluationAlwaysAsk or BetaManagedAgentsAgentToolEvaluationAuto`

  Names the resolved permission_policy that produced evaluated_permission, and under auto carries the judgement. Open union: clients must tolerate unknown variants.

  - `BetaManagedAgentsAgentToolEvaluationAlwaysAllow object`

    The resolved permission_policy was always_allow; accompanies evaluated_permission "allow".

    - `type: "always_allow"`

  - `BetaManagedAgentsAgentToolEvaluationAlwaysAsk object`

    The resolved permission_policy was always_ask; accompanies evaluated_permission "ask".

    - `type: "always_ask"`

  - `BetaManagedAgentsAgentToolEvaluationAuto object`

    The resolved permission_policy was auto: the server judged this invocation individually.

    - `type: "auto"`

    - `evaluated_permission: BetaManagedAgentsAgentAutoEvaluatedPermission`

      The server's judgement for this invocation.

      - `BetaManagedAgentsAgentAutoEvaluatedPermissionAllow object`

        The server judged the invocation safe to execute without client approval.

        - `type: "allow"`

      - `BetaManagedAgentsAgentAutoEvaluatedPermissionAsk object`

        The server reached no judgement; the invocation is held for client approval.

        - `type: "ask"`

        - `reason_code: string`

          The judgement's grounds in registry-bound terms, for client branching and audit rather than end-user display. Open registry; currently "indeterminate" (no judgement was reached). Clients must tolerate values outside this set.

          maxLength: 64

      - `BetaManagedAgentsAgentAutoEvaluatedPermissionDeny object`

        The server judged the invocation high-risk, or reached no judgement and did not hold it for client approval (for example, because the organization is out of credits or has reached a spend limit): it is not executed, and an error tool result is appended in its place.

        - `type: "deny"`

        - `reason_code: string`

          The judgement's grounds in registry-bound terms. Open registry; currently "high_risk" (judged high-risk; the call does not run) and "indeterminate" (no judgement was reached; the call does not run). Clients must tolerate values outside this set.

          maxLength: 64

### Beta Managed Agents Agent Tool Evaluation Always Allow

- `BetaManagedAgentsAgentToolEvaluationAlwaysAllow object`

  The resolved permission_policy was always_allow; accompanies evaluated_permission "allow".

  - `type: "always_allow"`

### Beta Managed Agents Agent Tool Evaluation Always Ask

- `BetaManagedAgentsAgentToolEvaluationAlwaysAsk object`

  The resolved permission_policy was always_ask; accompanies evaluated_permission "ask".

  - `type: "always_ask"`

### Beta Managed Agents Agent Tool Evaluation Auto

- `BetaManagedAgentsAgentToolEvaluationAuto object`

  The resolved permission_policy was auto: the server judged this invocation individually.

  - `type: "auto"`

  - `evaluated_permission: BetaManagedAgentsAgentAutoEvaluatedPermission`

    The server's judgement for this invocation.

    - `BetaManagedAgentsAgentAutoEvaluatedPermissionAllow object`

      The server judged the invocation safe to execute without client approval.

      - `type: "allow"`

    - `BetaManagedAgentsAgentAutoEvaluatedPermissionAsk object`

      The server reached no judgement; the invocation is held for client approval.

      - `type: "ask"`

      - `reason_code: string`

        The judgement's grounds in registry-bound terms, for client branching and audit rather than end-user display. Open registry; currently "indeterminate" (no judgement was reached). Clients must tolerate values outside this set.

        maxLength: 64

    - `BetaManagedAgentsAgentAutoEvaluatedPermissionDeny object`

      The server judged the invocation high-risk, or reached no judgement and did not hold it for client approval (for example, because the organization is out of credits or has reached a spend limit): it is not executed, and an error tool result is appended in its place.

      - `type: "deny"`

      - `reason_code: string`

        The judgement's grounds in registry-bound terms. Open registry; currently "high_risk" (judged high-risk; the call does not run) and "indeterminate" (no judgement was reached; the call does not run). Clients must tolerate values outside this set.

        maxLength: 64

### Beta Managed Agents Agent Tool Result Event

- `BetaManagedAgentsAgentToolResultEvent object`

  Event representing the result of an agent tool execution.

  - `type: "agent.tool_result"`

  - `id: string`

    Unique identifier for this event.

  - `processed_at: string`

    Timestamp when this event was processed.

    format: date-time

  - `tool_use_id: string`

    The id of the `agent.tool_use` event this result corresponds to.

  - `content: optional array of BetaManagedAgentsTextBlock or BetaManagedAgentsImageBlock or BetaManagedAgentsDocumentBlock or BetaManagedAgentsSearchResultBlock`

    The result content returned by the tool.

    - `BetaManagedAgentsTextBlock object`

      Regular text content.

      - `type: "text"`

      - `text: string`

        The text content.

        minLength: 1

    - `BetaManagedAgentsImageBlock object`

      Image content specified directly as base64 data or as a reference via a URL.

      - `type: "image"`

      - `source: BetaManagedAgentsBase64ImageSource or BetaManagedAgentsURLImageSource or BetaManagedAgentsFileImageSource`

        The source of the image data.

        - `BetaManagedAgentsBase64ImageSource object`

          Base64-encoded image data.

          - `type: "base64"`

          - `data: string`

            Base64-encoded image data.

            minLength: 1

          - `media_type: string`

            MIME type of the image (e.g., "image/png", "image/jpeg", "image/gif", "image/webp").

            minLength: 1

        - `BetaManagedAgentsURLImageSource object`

          Image referenced by URL.

          - `type: "url"`

          - `url: string`

            URL of the image to fetch.

            minLength: 1

        - `BetaManagedAgentsFileImageSource object`

          Image referenced by file ID.

          - `type: "file"`

          - `file_id: string`

            ID of a previously uploaded file.

            minLength: 1

    - `BetaManagedAgentsDocumentBlock object`

      Document content, either specified directly as base64 data, as text, or as a reference via a URL.

      - `type: "document"`

      - `source: BetaManagedAgentsBase64DocumentSource or BetaManagedAgentsPlainTextDocumentSource or BetaManagedAgentsURLDocumentSource or BetaManagedAgentsFileDocumentSource`

        The source of the document data.

        - `BetaManagedAgentsBase64DocumentSource object`

          Base64-encoded document data.

          - `type: "base64"`

          - `data: string`

            Base64-encoded document data.

            minLength: 1

          - `media_type: string`

            MIME type of the document (e.g., "application/pdf").

            minLength: 1

        - `BetaManagedAgentsPlainTextDocumentSource object`

          Plain text document content.

          - `type: "text"`

          - `data: string`

            The plain text content.

            minLength: 1

          - `media_type: "text/plain"`

            MIME type of the text content. Must be "text/plain".

        - `BetaManagedAgentsURLDocumentSource object`

          Document referenced by URL.

          - `type: "url"`

          - `url: string`

            URL of the document to fetch.

            minLength: 1

        - `BetaManagedAgentsFileDocumentSource object`

          Document referenced by file ID.

          - `type: "file"`

          - `file_id: string`

            ID of a previously uploaded file.

            minLength: 1

      - `context: optional string or null`

        Additional context about the document for the model.

      - `title: optional string or null`

        The title of the document.

    - `BetaManagedAgentsSearchResultBlock object`

      A block containing a web search result.

      - `type: "search_result"`

      - `citations: BetaManagedAgentsSearchResultCitations`

        Citation settings for this search result.

        - `enabled: boolean`

          Whether citations are enabled for this search result.

      - `content: array of BetaManagedAgentsSearchResultContent`

        Array of text content blocks from the search result.

        - `type: "text"`

        - `text: string`

          The text content.

          minLength: 1

      - `source: string`

        The URL source of the search result.

        minLength: 1

      - `title: string`

        The title of the search result.

        minLength: 1

  - `is_error: optional boolean or null`

    Whether the tool execution resulted in an error.

### Beta Managed Agents Agent Tool Use Event

- `BetaManagedAgentsAgentToolUseEvent object`

  Event emitted when the agent invokes a built-in agent tool.

  - `type: "agent.tool_use"`

  - `id: string`

    Unique identifier for this event.

  - `input: map[unknown]`

    Input parameters for the tool call.

  - `name: string`

    Name of the agent tool being used.

  - `processed_at: string`

    Timestamp when this event was processed.

    format: date-time

  - `evaluated_permission: optional BetaManagedAgentsAgentEvaluatedPermission`

    The evaluated permission policy for this tool invocation.

    - `"allow"`

    - `"ask"`

    - `"deny"`

  - `evaluation: optional BetaManagedAgentsAgentToolEvaluation`

    Which resolved permission_policy produced evaluated_permission: always_allow, always_ask, or auto (with the server's per-invocation judgement). Absent only when the server refused the call before any policy applied (for example, the named tool is not enabled in the session); such a refusal has evaluated_permission deny. An event recorded before this field existed reads as the arm its evaluated_permission implies (always_allow for allow, always_ask for ask).

    - `BetaManagedAgentsAgentToolEvaluationAlwaysAllow object`

      The resolved permission_policy was always_allow; accompanies evaluated_permission "allow".

      - `type: "always_allow"`

    - `BetaManagedAgentsAgentToolEvaluationAlwaysAsk object`

      The resolved permission_policy was always_ask; accompanies evaluated_permission "ask".

      - `type: "always_ask"`

    - `BetaManagedAgentsAgentToolEvaluationAuto object`

      The resolved permission_policy was auto: the server judged this invocation individually.

      - `type: "auto"`

      - `evaluated_permission: BetaManagedAgentsAgentAutoEvaluatedPermission`

        The server's judgement for this invocation.

        - `BetaManagedAgentsAgentAutoEvaluatedPermissionAllow object`

          The server judged the invocation safe to execute without client approval.

          - `type: "allow"`

        - `BetaManagedAgentsAgentAutoEvaluatedPermissionAsk object`

          The server reached no judgement; the invocation is held for client approval.

          - `type: "ask"`

          - `reason_code: string`

            The judgement's grounds in registry-bound terms, for client branching and audit rather than end-user display. Open registry; currently "indeterminate" (no judgement was reached). Clients must tolerate values outside this set.

            maxLength: 64

        - `BetaManagedAgentsAgentAutoEvaluatedPermissionDeny object`

          The server judged the invocation high-risk, or reached no judgement and did not hold it for client approval (for example, because the organization is out of credits or has reached a spend limit): it is not executed, and an error tool result is appended in its place.

          - `type: "deny"`

          - `reason_code: string`

            The judgement's grounds in registry-bound terms. Open registry; currently "high_risk" (judged high-risk; the call does not run) and "indeterminate" (no judgement was reached; the call does not run). Clients must tolerate values outside this set.

            maxLength: 64

  - `session_thread_id: optional string or null`

    When set, this event was cross-posted from a subagent's thread to surface its permission request on the primary thread's stream. Empty on the thread's own events. Informational only: the server routes the matching `user.tool_confirmation` or `user.tool_result` by `tool_use_id`, so clients do not send it back.

### Beta Managed Agents Base64 Document Source

- `BetaManagedAgentsBase64DocumentSource object`

  Base64-encoded document data.

  - `type: "base64"`

  - `data: string`

    Base64-encoded document data.

    minLength: 1

  - `media_type: string`

    MIME type of the document (e.g., "application/pdf").

    minLength: 1

### Beta Managed Agents Base64 Image Source

- `BetaManagedAgentsBase64ImageSource object`

  Base64-encoded image data.

  - `type: "base64"`

  - `data: string`

    Base64-encoded image data.

    minLength: 1

  - `media_type: string`

    MIME type of the image (e.g., "image/png", "image/jpeg", "image/gif", "image/webp").

    minLength: 1

### Beta Managed Agents Billing Error Object

- `BetaManagedAgentsBillingErrorObject object`

  The caller's organization or workspace cannot make model requests — out of credits or spend limit reached. Retrying with the same credentials will not succeed; the caller must resolve the billing state.

  - `type: "billing_error"`

  - `message: string`

    Human-readable error description.

  - `retry_status: BetaManagedAgentsRetryStatusRetrying or BetaManagedAgentsRetryStatusExhausted or BetaManagedAgentsRetryStatusTerminal`

    What the client should do next.

    - `BetaManagedAgentsRetryStatusRetrying object`

      The server is retrying automatically. Client should wait; the same error type may fire again as retrying, then once as exhausted when the retry budget runs out.

      - `type: "retrying"`

    - `BetaManagedAgentsRetryStatusExhausted object`

      This turn is dead and the session returns to idle. Client may send a new prompt. User messages that the agent has not yet read stay queued for a later turn. If the session has `async_tools` enabled, it can stay `running` with no time limit. The client can send a new prompt before it goes idle, which can end open tool calls. It can also go idle with `requires_action` if a tool call still waits on the client.

      - `type: "exhausted"`

    - `BetaManagedAgentsRetryStatusTerminal object`

      The session encountered a terminal error and will transition to `terminated` state.

      - `type: "terminal"`

### Beta Managed Agents Compaction Limit Reached Error Object

- `BetaManagedAgentsCompactionLimitReachedErrorObject object`

  The turn stopped because the context was compacted the maximum number of times in a row without the model producing a message or a tool call, not because a request failed. The thread goes idle with `stop_reason: retries_exhausted` (a child thread then terminates); the next `user.message` starts a new turn. If the session has `async_tools` enabled, the thread can stay `running` first. It can also go idle with `requires_action`, without terminating, if a tool call still waits on the client.

  - `type: "compaction_limit_reached_error"`

  - `message: string`

    Human-readable error description.

  - `retry_status: BetaManagedAgentsRetryStatusRetrying or BetaManagedAgentsRetryStatusExhausted or BetaManagedAgentsRetryStatusTerminal`

    What the client should do next.

    - `BetaManagedAgentsRetryStatusRetrying object`

      The server is retrying automatically. Client should wait; the same error type may fire again as retrying, then once as exhausted when the retry budget runs out.

      - `type: "retrying"`

    - `BetaManagedAgentsRetryStatusExhausted object`

      This turn is dead and the session returns to idle. Client may send a new prompt. User messages that the agent has not yet read stay queued for a later turn. If the session has `async_tools` enabled, it can stay `running` with no time limit. The client can send a new prompt before it goes idle, which can end open tool calls. It can also go idle with `requires_action` if a tool call still waits on the client.

      - `type: "exhausted"`

    - `BetaManagedAgentsRetryStatusTerminal object`

      The session encountered a terminal error and will transition to `terminated` state.

      - `type: "terminal"`

### Beta Managed Agents Credential Host Unreachable Error Object

- `BetaManagedAgentsCredentialHostUnreachableErrorObject object`

  An `environment_variable` credential's `auth.networking.allowed_hosts` includes a host the environment's network policy does not permit.

  - `type: "credential_host_unreachable_error"`

  - `credential_id: string`

    ID of the affected credential.

  - `message: string`

    Human-readable error description.

  - `retry_status: BetaManagedAgentsRetryStatusRetrying or BetaManagedAgentsRetryStatusExhausted or BetaManagedAgentsRetryStatusTerminal`

    What the client should do next.

    - `BetaManagedAgentsRetryStatusRetrying object`

      The server is retrying automatically. Client should wait; the same error type may fire again as retrying, then once as exhausted when the retry budget runs out.

      - `type: "retrying"`

    - `BetaManagedAgentsRetryStatusExhausted object`

      This turn is dead and the session returns to idle. Client may send a new prompt. User messages that the agent has not yet read stay queued for a later turn. If the session has `async_tools` enabled, it can stay `running` with no time limit. The client can send a new prompt before it goes idle, which can end open tool calls. It can also go idle with `requires_action` if a tool call still waits on the client.

      - `type: "exhausted"`

    - `BetaManagedAgentsRetryStatusTerminal object`

      The session encountered a terminal error and will transition to `terminated` state.

      - `type: "terminal"`

  - `vault_id: string`

    ID of the vault containing the affected credential.

### Beta Managed Agents Document Block

- `BetaManagedAgentsDocumentBlock object`

  Document content, either specified directly as base64 data, as text, or as a reference via a URL.

  - `type: "document"`

  - `source: BetaManagedAgentsBase64DocumentSource or BetaManagedAgentsPlainTextDocumentSource or BetaManagedAgentsURLDocumentSource or BetaManagedAgentsFileDocumentSource`

    The source of the document data.

    - `BetaManagedAgentsBase64DocumentSource object`

      Base64-encoded document data.

      - `type: "base64"`

      - `data: string`

        Base64-encoded document data.

        minLength: 1

      - `media_type: string`

        MIME type of the document (e.g., "application/pdf").

        minLength: 1

    - `BetaManagedAgentsPlainTextDocumentSource object`

      Plain text document content.

      - `type: "text"`

      - `data: string`

        The plain text content.

        minLength: 1

      - `media_type: "text/plain"`

        MIME type of the text content. Must be "text/plain".

    - `BetaManagedAgentsURLDocumentSource object`

      Document referenced by URL.

      - `type: "url"`

      - `url: string`

        URL of the document to fetch.

        minLength: 1

    - `BetaManagedAgentsFileDocumentSource object`

      Document referenced by file ID.

      - `type: "file"`

      - `file_id: string`

        ID of a previously uploaded file.

        minLength: 1

  - `context: optional string or null`

    Additional context about the document for the model.

  - `title: optional string or null`

    The title of the document.

### Beta Managed Agents Event Params

- `BetaManagedAgentsEventParams = BetaManagedAgentsUserMessageEventParams or BetaManagedAgentsUserInterruptEventParams or BetaManagedAgentsUserToolConfirmationEventParams or 4 more`

  Union type for event parameters that can be sent to a session.

  - `BetaManagedAgentsUserMessageEventParams object`

    Parameters for sending a user message to the session.

    - `type: "user.message"`

    - `content: array of BetaManagedAgentsTextBlock or BetaManagedAgentsImageBlock or BetaManagedAgentsDocumentBlock or BetaManagedAgentsRedactedBlock`

      Array of content blocks for the user message.

      - `BetaManagedAgentsTextBlock object`

        Regular text content.

        - `type: "text"`

        - `text: string`

          The text content.

          minLength: 1

      - `BetaManagedAgentsImageBlock object`

        Image content specified directly as base64 data or as a reference via a URL.

        - `type: "image"`

        - `source: BetaManagedAgentsBase64ImageSource or BetaManagedAgentsURLImageSource or BetaManagedAgentsFileImageSource`

          The source of the image data.

          - `BetaManagedAgentsBase64ImageSource object`

            Base64-encoded image data.

            - `type: "base64"`

            - `data: string`

              Base64-encoded image data.

              minLength: 1

            - `media_type: string`

              MIME type of the image (e.g., "image/png", "image/jpeg", "image/gif", "image/webp").

              minLength: 1

          - `BetaManagedAgentsURLImageSource object`

            Image referenced by URL.

            - `type: "url"`

            - `url: string`

              URL of the image to fetch.

              minLength: 1

          - `BetaManagedAgentsFileImageSource object`

            Image referenced by file ID.

            - `type: "file"`

            - `file_id: string`

              ID of a previously uploaded file.

              minLength: 1

      - `BetaManagedAgentsDocumentBlock object`

        Document content, either specified directly as base64 data, as text, or as a reference via a URL.

        - `type: "document"`

        - `source: BetaManagedAgentsBase64DocumentSource or BetaManagedAgentsPlainTextDocumentSource or BetaManagedAgentsURLDocumentSource or BetaManagedAgentsFileDocumentSource`

          The source of the document data.

          - `BetaManagedAgentsBase64DocumentSource object`

            Base64-encoded document data.

            - `type: "base64"`

            - `data: string`

              Base64-encoded document data.

              minLength: 1

            - `media_type: string`

              MIME type of the document (e.g., "application/pdf").

              minLength: 1

          - `BetaManagedAgentsPlainTextDocumentSource object`

            Plain text document content.

            - `type: "text"`

            - `data: string`

              The plain text content.

              minLength: 1

            - `media_type: "text/plain"`

              MIME type of the text content. Must be "text/plain".

          - `BetaManagedAgentsURLDocumentSource object`

            Document referenced by URL.

            - `type: "url"`

            - `url: string`

              URL of the document to fetch.

              minLength: 1

          - `BetaManagedAgentsFileDocumentSource object`

            Document referenced by file ID.

            - `type: "file"`

            - `file_id: string`

              ID of a previously uploaded file.

              minLength: 1

        - `context: optional string or null`

          Additional context about the document for the model.

        - `title: optional string or null`

          The title of the document.

      - `BetaManagedAgentsRedactedBlock object`

        Placeholder for content withheld by Anthropic model policy.

        - `type: "redacted"`

  - `BetaManagedAgentsUserInterruptEventParams object`

    Parameters for sending an interrupt to pause the agent.

    - `type: "user.interrupt"`

    - `session_thread_id: optional string or null`

      If absent, interrupts every non-archived thread in a multiagent session (or the primary alone in a single-agent session). If present, interrupts only the named thread.

  - `BetaManagedAgentsUserToolConfirmationEventParams object`

    Parameters for confirming or denying a tool execution request.

    - `type: "user.tool_confirmation"`

    - `result: "allow" or "deny"`

      The confirmation result: 'allow' or 'deny'.

      - `"allow"`

      - `"deny"`

    - `tool_use_id: string`

      The id of the `agent.tool_use`, `agent.mcp_tool_use` or `agent.custom_tool_use` event this confirmation answers. That event has `evaluated_permission` `ask`. Answer as soon as it arrives. A `session.status_idle` [event's](https://platform.claude.com/docs/en/api/beta/sessions/events/list?sdk=http#beta_managed_agents_session_requires_action.event_ids) `stop_reason.event_ids` field can also list the id, but that event can come much later, or never.

      minLength: 1, maxLength: 128

    - `deny_message: optional string or null`

      Optional message providing context for a 'deny' decision. Only allowed when result is 'deny'.

      maxLength: 10000

  - `BetaManagedAgentsUserCustomToolResultEventParams object`

    Parameters for providing the result of a custom tool execution.

    - `type: "user.custom_tool_result"`

    - `custom_tool_use_id: string`

      The id of the `agent.custom_tool_use` event this result corresponds to. A `session.status_idle` [event's](https://platform.claude.com/docs/en/api/beta/sessions/events/list?sdk=http#beta_managed_agents_session_requires_action.event_ids) `stop_reason.event_ids` field can also list the id, but that event can come much later, or never.

      minLength: 1, maxLength: 128

    - `content: optional array of BetaManagedAgentsTextBlock or BetaManagedAgentsImageBlock or BetaManagedAgentsDocumentBlock or BetaManagedAgentsSearchResultBlock`

      The result content returned by the tool.

      - `BetaManagedAgentsTextBlock object`

        Regular text content.

      - `BetaManagedAgentsImageBlock object`

        Image content specified directly as base64 data or as a reference via a URL.

      - `BetaManagedAgentsDocumentBlock object`

        Document content, either specified directly as base64 data, as text, or as a reference via a URL.

      - `BetaManagedAgentsSearchResultBlock object`

        A block containing a web search result.

        - `type: "search_result"`

        - `citations: BetaManagedAgentsSearchResultCitations`

          Citation settings for this search result.

          - `enabled: boolean`

            Whether citations are enabled for this search result.

        - `content: array of BetaManagedAgentsSearchResultContent`

          Array of text content blocks from the search result.

          - `type: "text"`

          - `text: string`

            The text content.

            minLength: 1

        - `source: string`

          The URL source of the search result.

          minLength: 1

        - `title: string`

          The title of the search result.

          minLength: 1

    - `is_error: optional boolean or null`

      Whether the tool execution resulted in an error.

  - `BetaManagedAgentsUserDefineOutcomeEventParams object`

    Parameters for defining an outcome the agent should work toward. The agent begins work on receipt.

    - `type: "user.define_outcome"`

    - `description: string`

      What the agent should produce. This is the task specification.

    - `rubric: BetaManagedAgentsFileRubricParams or BetaManagedAgentsTextRubricParams`

      How to grade the outcome. Text or file reference.

      - `BetaManagedAgentsFileRubricParams object`

        Rubric referenced by a file uploaded via the Files API.

        - `type: "file"`

        - `file_id: string`

          ID of the rubric file.

      - `BetaManagedAgentsTextRubricParams object`

        Rubric content provided inline as text.

        - `type: "text"`

        - `content: string`

          Rubric content. Plain text or markdown — the grader treats it as freeform text. Maximum 262144 characters.

          maxLength: 262144

    - `max_iterations: optional number or null`

      Eval→revision cycles before giving up. Default 3, max 20.

      format: int32

  - `BetaManagedAgentsUserToolResultEventParams object`

    Parameters for providing the result of an agent-toolset tool execution. Only valid on `self_hosted` environments, where sandbox-routed tools are executed by the client rather than the server.

    - `type: "user.tool_result"`

    - `tool_use_id: string`

      The id of the `agent.tool_use` event this result corresponds to, which can be found in the last `session.status_idle` [event's](https://platform.claude.com/docs/en/api/beta/sessions/events/list?sdk=http#beta_managed_agents_session_requires_action.event_ids) `stop_reason.event_ids` field. If the session has `async_tools` enabled, the session may never enter the idle state, so watch for `agent.tool_use` events and not session status. Run a call only if its `evaluated_permission` is `allow`, or after a `user.tool_confirmation` allows it.

      minLength: 1, maxLength: 128

    - `content: optional array of BetaManagedAgentsTextBlock or BetaManagedAgentsImageBlock or BetaManagedAgentsDocumentBlock or BetaManagedAgentsSearchResultBlock`

      The result content returned by the tool.

      - `BetaManagedAgentsTextBlock object`

        Regular text content.

      - `BetaManagedAgentsImageBlock object`

        Image content specified directly as base64 data or as a reference via a URL.

      - `BetaManagedAgentsDocumentBlock object`

        Document content, either specified directly as base64 data, as text, or as a reference via a URL.

      - `BetaManagedAgentsSearchResultBlock object`

        A block containing a web search result.

    - `is_error: optional boolean or null`

      Whether the tool execution resulted in an error.

  - `BetaManagedAgentsSystemMessageEventParams object`

    Privileged context for the accompanying turn and all subsequent turns, appended to the session's system context as a `role: "system"` turn rather than replacing the top-level system prompt. At most one per request: it must be the final event and immediately follow the `user.message`, `user.tool_result`, or `user.custom_tool_result` it accompanies. Only supported on models that accept mid-conversation system messages.

    - `type: "system.message"`

    - `content: array of BetaManagedAgentsSystemContentBlock`

      System content blocks to append. Text-only.

      - `type: "text"`

      - `text: string`

        The text content.

        minLength: 1

### Beta Managed Agents File Document Source

- `BetaManagedAgentsFileDocumentSource object`

  Document referenced by file ID.

  - `type: "file"`

  - `file_id: string`

    ID of a previously uploaded file.

    minLength: 1

### Beta Managed Agents File Image Source

- `BetaManagedAgentsFileImageSource object`

  Image referenced by file ID.

  - `type: "file"`

  - `file_id: string`

    ID of a previously uploaded file.

    minLength: 1

### Beta Managed Agents File Not Found Error Object

- `BetaManagedAgentsFileNotFoundErrorObject object`

  The agent went on without an image or document, because its File no longer exists or the session cannot access it.

  - `type: "file_not_found_error"`

  - `content_index: number or null`

    The block's zero-based position in that event's `content`. Null when the position is not known.

    format: int32

  - `event_id: string or null`

    The `id` of the event whose `content` holds the block. Null when the event is not known.

  - `message: string`

    Human-readable error description.

  - `retry_status: BetaManagedAgentsRetryStatusRetrying or BetaManagedAgentsRetryStatusExhausted or BetaManagedAgentsRetryStatusTerminal`

    What the client should do next. Always `retrying`: the session keeps running without the content block.

    - `BetaManagedAgentsRetryStatusRetrying object`

      The server is retrying automatically. Client should wait; the same error type may fire again as retrying, then once as exhausted when the retry budget runs out.

      - `type: "retrying"`

    - `BetaManagedAgentsRetryStatusExhausted object`

      This turn is dead and the session returns to idle. Client may send a new prompt. User messages that the agent has not yet read stay queued for a later turn. If the session has `async_tools` enabled, it can stay `running` with no time limit. The client can send a new prompt before it goes idle, which can end open tool calls. It can also go idle with `requires_action` if a tool call still waits on the client.

      - `type: "exhausted"`

    - `BetaManagedAgentsRetryStatusTerminal object`

      The session encountered a terminal error and will transition to `terminated` state.

      - `type: "terminal"`

### Beta Managed Agents File Rubric

- `BetaManagedAgentsFileRubric object`

  Rubric referenced by a file uploaded via the Files API.

  - `type: "file"`

  - `file_id: string`

    ID of the rubric file.

### Beta Managed Agents File Rubric Params

- `BetaManagedAgentsFileRubricParams object`

  Rubric referenced by a file uploaded via the Files API.

  - `type: "file"`

  - `file_id: string`

    ID of the rubric file.

### Beta Managed Agents Image Block

- `BetaManagedAgentsImageBlock object`

  Image content specified directly as base64 data or as a reference via a URL.

  - `type: "image"`

  - `source: BetaManagedAgentsBase64ImageSource or BetaManagedAgentsURLImageSource or BetaManagedAgentsFileImageSource`

    The source of the image data.

    - `BetaManagedAgentsBase64ImageSource object`

      Base64-encoded image data.

      - `type: "base64"`

      - `data: string`

        Base64-encoded image data.

        minLength: 1

      - `media_type: string`

        MIME type of the image (e.g., "image/png", "image/jpeg", "image/gif", "image/webp").

        minLength: 1

    - `BetaManagedAgentsURLImageSource object`

      Image referenced by URL.

      - `type: "url"`

      - `url: string`

        URL of the image to fetch.

        minLength: 1

    - `BetaManagedAgentsFileImageSource object`

      Image referenced by file ID.

      - `type: "file"`

      - `file_id: string`

        ID of a previously uploaded file.

        minLength: 1

### Beta Managed Agents Image Dimensions Too Large Error Object

- `BetaManagedAgentsImageDimensionsTooLargeErrorObject object`

  The agent went on without an image, because its width or height is over the limit. The limit is lower on a model request with many images.

  - `type: "image_dimensions_too_large_error"`

  - `content_index: number or null`

    The block's zero-based position in that event's `content`. Null when the position is not known.

    format: int32

  - `event_id: string or null`

    The `id` of the event whose `content` holds the block. Null when the event is not known.

  - `message: string`

    Human-readable error description.

  - `retry_status: BetaManagedAgentsRetryStatusRetrying or BetaManagedAgentsRetryStatusExhausted or BetaManagedAgentsRetryStatusTerminal`

    What the client should do next. Always `retrying`: the session keeps running without the content block.

    - `BetaManagedAgentsRetryStatusRetrying object`

      The server is retrying automatically. Client should wait; the same error type may fire again as retrying, then once as exhausted when the retry budget runs out.

      - `type: "retrying"`

    - `BetaManagedAgentsRetryStatusExhausted object`

      This turn is dead and the session returns to idle. Client may send a new prompt. User messages that the agent has not yet read stay queued for a later turn. If the session has `async_tools` enabled, it can stay `running` with no time limit. The client can send a new prompt before it goes idle, which can end open tool calls. It can also go idle with `requires_action` if a tool call still waits on the client.

      - `type: "exhausted"`

    - `BetaManagedAgentsRetryStatusTerminal object`

      The session encountered a terminal error and will transition to `terminated` state.

      - `type: "terminal"`

### Beta Managed Agents Max Workflow Runs Workflow Run Error Object

- `BetaManagedAgentsMaxWorkflowRunsWorkflowRunErrorObject object`

  No run was created, because the session was at its limit of open workflow runs, which are runs that have not ended. Only `workflow_run.error` carries this type.

  - `type: "max_workflow_runs_error"`

  - `message: string`

    Short explanation written by the server. It never contains content from the run or its agents.

### Beta Managed Agents MCP Authentication Failed Error Object

- `BetaManagedAgentsMCPAuthenticationFailedErrorObject object`

  Authentication to an MCP server failed.

  - `type: "mcp_authentication_failed_error"`

  - `mcp_server_name: string`

    Name of the MCP server that failed authentication.

  - `message: string`

    Human-readable error description.

  - `retry_status: BetaManagedAgentsRetryStatusRetrying or BetaManagedAgentsRetryStatusExhausted or BetaManagedAgentsRetryStatusTerminal`

    What the client should do next.

    - `BetaManagedAgentsRetryStatusRetrying object`

      The server is retrying automatically. Client should wait; the same error type may fire again as retrying, then once as exhausted when the retry budget runs out.

      - `type: "retrying"`

    - `BetaManagedAgentsRetryStatusExhausted object`

      This turn is dead and the session returns to idle. Client may send a new prompt. User messages that the agent has not yet read stay queued for a later turn. If the session has `async_tools` enabled, it can stay `running` with no time limit. The client can send a new prompt before it goes idle, which can end open tool calls. It can also go idle with `requires_action` if a tool call still waits on the client.

      - `type: "exhausted"`

    - `BetaManagedAgentsRetryStatusTerminal object`

      The session encountered a terminal error and will transition to `terminated` state.

      - `type: "terminal"`

### Beta Managed Agents MCP Connection Failed Error Object

- `BetaManagedAgentsMCPConnectionFailedErrorObject object`

  Failed to connect to an MCP server.

  - `type: "mcp_connection_failed_error"`

  - `mcp_server_name: string`

    Name of the MCP server that failed to connect.

  - `message: string`

    Human-readable error description.

  - `retry_status: BetaManagedAgentsRetryStatusRetrying or BetaManagedAgentsRetryStatusExhausted or BetaManagedAgentsRetryStatusTerminal`

    What the client should do next.

    - `BetaManagedAgentsRetryStatusRetrying object`

      The server is retrying automatically. Client should wait; the same error type may fire again as retrying, then once as exhausted when the retry budget runs out.

      - `type: "retrying"`

    - `BetaManagedAgentsRetryStatusExhausted object`

      This turn is dead and the session returns to idle. Client may send a new prompt. User messages that the agent has not yet read stay queued for a later turn. If the session has `async_tools` enabled, it can stay `running` with no time limit. The client can send a new prompt before it goes idle, which can end open tool calls. It can also go idle with `requires_action` if a tool call still waits on the client.

      - `type: "exhausted"`

    - `BetaManagedAgentsRetryStatusTerminal object`

      The session encountered a terminal error and will transition to `terminated` state.

      - `type: "terminal"`

### Beta Managed Agents Media Download Failed Error Object

- `BetaManagedAgentsMediaDownloadFailedErrorObject object`

  The agent went on without an image or document, because its URL could not be downloaded.

  - `type: "media_download_failed_error"`

  - `content_index: number or null`

    The block's zero-based position in that event's `content`. Null when the position is not known.

    format: int32

  - `event_id: string or null`

    The `id` of the event whose `content` holds the block. Null when the event is not known.

  - `message: string`

    Human-readable error description.

  - `retry_status: BetaManagedAgentsRetryStatusRetrying or BetaManagedAgentsRetryStatusExhausted or BetaManagedAgentsRetryStatusTerminal`

    What the client should do next. Always `retrying`: the session keeps running without the content block.

    - `BetaManagedAgentsRetryStatusRetrying object`

      The server is retrying automatically. Client should wait; the same error type may fire again as retrying, then once as exhausted when the retry budget runs out.

      - `type: "retrying"`

    - `BetaManagedAgentsRetryStatusExhausted object`

      This turn is dead and the session returns to idle. Client may send a new prompt. User messages that the agent has not yet read stay queued for a later turn. If the session has `async_tools` enabled, it can stay `running` with no time limit. The client can send a new prompt before it goes idle, which can end open tool calls. It can also go idle with `requires_action` if a tool call still waits on the client.

      - `type: "exhausted"`

    - `BetaManagedAgentsRetryStatusTerminal object`

      The session encountered a terminal error and will transition to `terminated` state.

      - `type: "terminal"`

### Beta Managed Agents Media Processing Failed Error Object

- `BetaManagedAgentsMediaProcessingFailedErrorObject object`

  The agent went on without an image or document, because its content could not be read.

  - `type: "media_processing_failed_error"`

  - `content_index: number or null`

    The block's zero-based position in that event's `content`. Null when the position is not known.

    format: int32

  - `event_id: string or null`

    The `id` of the event whose `content` holds the block. Null when the event is not known.

  - `message: string`

    Human-readable error description.

  - `retry_status: BetaManagedAgentsRetryStatusRetrying or BetaManagedAgentsRetryStatusExhausted or BetaManagedAgentsRetryStatusTerminal`

    What the client should do next. Always `retrying`: the session keeps running without the content block.

    - `BetaManagedAgentsRetryStatusRetrying object`

      The server is retrying automatically. Client should wait; the same error type may fire again as retrying, then once as exhausted when the retry budget runs out.

      - `type: "retrying"`

    - `BetaManagedAgentsRetryStatusExhausted object`

      This turn is dead and the session returns to idle. Client may send a new prompt. User messages that the agent has not yet read stay queued for a later turn. If the session has `async_tools` enabled, it can stay `running` with no time limit. The client can send a new prompt before it goes idle, which can end open tool calls. It can also go idle with `requires_action` if a tool call still waits on the client.

      - `type: "exhausted"`

    - `BetaManagedAgentsRetryStatusTerminal object`

      The session encountered a terminal error and will transition to `terminated` state.

      - `type: "terminal"`

### Beta Managed Agents Media Rejected Error Object

- `BetaManagedAgentsMediaRejectedErrorObject object`

  The agent went on without an image or document, because a model request was rejected for a cause that has no type of its own. The image or document may be fine.

  - `type: "media_rejected_error"`

  - `content_index: number or null`

    The block's zero-based position in that event's `content`. Null when the position is not known.

    format: int32

  - `event_id: string or null`

    The `id` of the event whose `content` holds the block. Null when the event is not known.

  - `message: string`

    Human-readable error description.

  - `retry_status: BetaManagedAgentsRetryStatusRetrying or BetaManagedAgentsRetryStatusExhausted or BetaManagedAgentsRetryStatusTerminal`

    What the client should do next. Always `retrying`: the session keeps running without the content block.

    - `BetaManagedAgentsRetryStatusRetrying object`

      The server is retrying automatically. Client should wait; the same error type may fire again as retrying, then once as exhausted when the retry budget runs out.

      - `type: "retrying"`

    - `BetaManagedAgentsRetryStatusExhausted object`

      This turn is dead and the session returns to idle. Client may send a new prompt. User messages that the agent has not yet read stay queued for a later turn. If the session has `async_tools` enabled, it can stay `running` with no time limit. The client can send a new prompt before it goes idle, which can end open tool calls. It can also go idle with `requires_action` if a tool call still waits on the client.

      - `type: "exhausted"`

    - `BetaManagedAgentsRetryStatusTerminal object`

      The session encountered a terminal error and will transition to `terminated` state.

      - `type: "terminal"`

### Beta Managed Agents Model Overloaded Error Object

- `BetaManagedAgentsModelOverloadedErrorObject object`

  The model is currently overloaded. Emitted after automatic retries are exhausted.

  - `type: "model_overloaded_error"`

  - `message: string`

    Human-readable error description.

  - `retry_status: BetaManagedAgentsRetryStatusRetrying or BetaManagedAgentsRetryStatusExhausted or BetaManagedAgentsRetryStatusTerminal`

    What the client should do next.

    - `BetaManagedAgentsRetryStatusRetrying object`

      The server is retrying automatically. Client should wait; the same error type may fire again as retrying, then once as exhausted when the retry budget runs out.

      - `type: "retrying"`

    - `BetaManagedAgentsRetryStatusExhausted object`

      This turn is dead and the session returns to idle. Client may send a new prompt. User messages that the agent has not yet read stay queued for a later turn. If the session has `async_tools` enabled, it can stay `running` with no time limit. The client can send a new prompt before it goes idle, which can end open tool calls. It can also go idle with `requires_action` if a tool call still waits on the client.

      - `type: "exhausted"`

    - `BetaManagedAgentsRetryStatusTerminal object`

      The session encountered a terminal error and will transition to `terminated` state.

      - `type: "terminal"`

### Beta Managed Agents Model Rate Limited Error Object

- `BetaManagedAgentsModelRateLimitedErrorObject object`

  The model request was rate-limited.

  - `type: "model_rate_limited_error"`

  - `message: string`

    Human-readable error description.

  - `retry_status: BetaManagedAgentsRetryStatusRetrying or BetaManagedAgentsRetryStatusExhausted or BetaManagedAgentsRetryStatusTerminal`

    What the client should do next.

    - `BetaManagedAgentsRetryStatusRetrying object`

      The server is retrying automatically. Client should wait; the same error type may fire again as retrying, then once as exhausted when the retry budget runs out.

      - `type: "retrying"`

    - `BetaManagedAgentsRetryStatusExhausted object`

      This turn is dead and the session returns to idle. Client may send a new prompt. User messages that the agent has not yet read stay queued for a later turn. If the session has `async_tools` enabled, it can stay `running` with no time limit. The client can send a new prompt before it goes idle, which can end open tool calls. It can also go idle with `requires_action` if a tool call still waits on the client.

      - `type: "exhausted"`

    - `BetaManagedAgentsRetryStatusTerminal object`

      The session encountered a terminal error and will transition to `terminated` state.

      - `type: "terminal"`

### Beta Managed Agents Model Request Failed Error Object

- `BetaManagedAgentsModelRequestFailedErrorObject object`

  A model request failed for a reason other than overload or rate-limiting.

  - `type: "model_request_failed_error"`

  - `message: string`

    Human-readable error description.

  - `retry_status: BetaManagedAgentsRetryStatusRetrying or BetaManagedAgentsRetryStatusExhausted or BetaManagedAgentsRetryStatusTerminal`

    What the client should do next.

    - `BetaManagedAgentsRetryStatusRetrying object`

      The server is retrying automatically. Client should wait; the same error type may fire again as retrying, then once as exhausted when the retry budget runs out.

      - `type: "retrying"`

    - `BetaManagedAgentsRetryStatusExhausted object`

      This turn is dead and the session returns to idle. Client may send a new prompt. User messages that the agent has not yet read stay queued for a later turn. If the session has `async_tools` enabled, it can stay `running` with no time limit. The client can send a new prompt before it goes idle, which can end open tool calls. It can also go idle with `requires_action` if a tool call still waits on the client.

      - `type: "exhausted"`

    - `BetaManagedAgentsRetryStatusTerminal object`

      The session encountered a terminal error and will transition to `terminated` state.

      - `type: "terminal"`

### Beta Managed Agents Plain Text Document Source

- `BetaManagedAgentsPlainTextDocumentSource object`

  Plain text document content.

  - `type: "text"`

  - `data: string`

    The plain text content.

    minLength: 1

  - `media_type: "text/plain"`

    MIME type of the text content. Must be "text/plain".

### Beta Managed Agents Program Workflow Run Error Object

- `BetaManagedAgentsProgramWorkflowRunErrorObject object`

  The plan, a program that the agent wrote, failed, or the server refused it.

  - `type: "program_error"`

  - `message: string`

    Short explanation written by the server. It never contains content from the run or its agents.

### Beta Managed Agents Redacted Block

- `BetaManagedAgentsRedactedBlock object`

  Placeholder for content withheld by Anthropic model policy.

  - `type: "redacted"`

### Beta Managed Agents Repository Authentication Error Object

- `BetaManagedAgentsRepositoryAuthenticationErrorObject object`

  The repository host rejected the credentials, or required credentials and received none.

  - `type: "repository_authentication_error"`

  - `message: string`

    Human-readable error description.

  - `repository_url: string or null`

    URL of the repository that could not be cloned. Null when it could not be identified.

  - `retry_status: BetaManagedAgentsRetryStatusRetrying or BetaManagedAgentsRetryStatusExhausted or BetaManagedAgentsRetryStatusTerminal`

    What the client should do next. Always `retrying`: the session keeps running without the repository.

    - `BetaManagedAgentsRetryStatusRetrying object`

      The server is retrying automatically. Client should wait; the same error type may fire again as retrying, then once as exhausted when the retry budget runs out.

      - `type: "retrying"`

    - `BetaManagedAgentsRetryStatusExhausted object`

      This turn is dead and the session returns to idle. Client may send a new prompt. User messages that the agent has not yet read stay queued for a later turn. If the session has `async_tools` enabled, it can stay `running` with no time limit. The client can send a new prompt before it goes idle, which can end open tool calls. It can also go idle with `requires_action` if a tool call still waits on the client.

      - `type: "exhausted"`

    - `BetaManagedAgentsRetryStatusTerminal object`

      The session encountered a terminal error and will transition to `terminated` state.

      - `type: "terminal"`

### Beta Managed Agents Repository Checkout Error Object

- `BetaManagedAgentsRepositoryCheckoutErrorObject object`

  The requested branch or commit does not exist in the repository.

  - `type: "repository_checkout_error"`

  - `message: string`

    Human-readable error description.

  - `repository_url: string or null`

    URL of the repository that could not be cloned. Null when it could not be identified.

  - `retry_status: BetaManagedAgentsRetryStatusRetrying or BetaManagedAgentsRetryStatusExhausted or BetaManagedAgentsRetryStatusTerminal`

    What the client should do next. Always `retrying`: the session keeps running without the repository.

    - `BetaManagedAgentsRetryStatusRetrying object`

      The server is retrying automatically. Client should wait; the same error type may fire again as retrying, then once as exhausted when the retry budget runs out.

      - `type: "retrying"`

    - `BetaManagedAgentsRetryStatusExhausted object`

      This turn is dead and the session returns to idle. Client may send a new prompt. User messages that the agent has not yet read stay queued for a later turn. If the session has `async_tools` enabled, it can stay `running` with no time limit. The client can send a new prompt before it goes idle, which can end open tool calls. It can also go idle with `requires_action` if a tool call still waits on the client.

      - `type: "exhausted"`

    - `BetaManagedAgentsRetryStatusTerminal object`

      The session encountered a terminal error and will transition to `terminated` state.

      - `type: "terminal"`

### Beta Managed Agents Repository Clone Error Object

- `BetaManagedAgentsRepositoryCloneErrorObject object`

  The repository could not be cloned.

  - `type: "repository_clone_error"`

  - `message: string`

    Human-readable error description.

  - `repository_url: string or null`

    URL of the repository that could not be cloned. Null when it could not be identified.

  - `retry_status: BetaManagedAgentsRetryStatusRetrying or BetaManagedAgentsRetryStatusExhausted or BetaManagedAgentsRetryStatusTerminal`

    What the client should do next. Always `retrying`: the session keeps running without the repository.

    - `BetaManagedAgentsRetryStatusRetrying object`

      The server is retrying automatically. Client should wait; the same error type may fire again as retrying, then once as exhausted when the retry budget runs out.

      - `type: "retrying"`

    - `BetaManagedAgentsRetryStatusExhausted object`

      This turn is dead and the session returns to idle. Client may send a new prompt. User messages that the agent has not yet read stay queued for a later turn. If the session has `async_tools` enabled, it can stay `running` with no time limit. The client can send a new prompt before it goes idle, which can end open tool calls. It can also go idle with `requires_action` if a tool call still waits on the client.

      - `type: "exhausted"`

    - `BetaManagedAgentsRetryStatusTerminal object`

      The session encountered a terminal error and will transition to `terminated` state.

      - `type: "terminal"`

### Beta Managed Agents Repository Forbidden Error Object

- `BetaManagedAgentsRepositoryForbiddenErrorObject object`

  The repository host refused access to the repository.

  - `type: "repository_forbidden_error"`

  - `message: string`

    Human-readable error description.

  - `repository_url: string or null`

    URL of the repository that could not be cloned. Null when it could not be identified.

  - `retry_status: BetaManagedAgentsRetryStatusRetrying or BetaManagedAgentsRetryStatusExhausted or BetaManagedAgentsRetryStatusTerminal`

    What the client should do next. Always `retrying`: the session keeps running without the repository.

    - `BetaManagedAgentsRetryStatusRetrying object`

      The server is retrying automatically. Client should wait; the same error type may fire again as retrying, then once as exhausted when the retry budget runs out.

      - `type: "retrying"`

    - `BetaManagedAgentsRetryStatusExhausted object`

      This turn is dead and the session returns to idle. Client may send a new prompt. User messages that the agent has not yet read stay queued for a later turn. If the session has `async_tools` enabled, it can stay `running` with no time limit. The client can send a new prompt before it goes idle, which can end open tool calls. It can also go idle with `requires_action` if a tool call still waits on the client.

      - `type: "exhausted"`

    - `BetaManagedAgentsRetryStatusTerminal object`

      The session encountered a terminal error and will transition to `terminated` state.

      - `type: "terminal"`

### Beta Managed Agents Repository Not Found Error Object

- `BetaManagedAgentsRepositoryNotFoundErrorObject object`

  The repository host reported the repository as not found.

  - `type: "repository_not_found_error"`

  - `message: string`

    Human-readable error description.

  - `repository_url: string or null`

    URL of the repository that could not be cloned. Null when it could not be identified.

  - `retry_status: BetaManagedAgentsRetryStatusRetrying or BetaManagedAgentsRetryStatusExhausted or BetaManagedAgentsRetryStatusTerminal`

    What the client should do next. Always `retrying`: the session keeps running without the repository.

    - `BetaManagedAgentsRetryStatusRetrying object`

      The server is retrying automatically. Client should wait; the same error type may fire again as retrying, then once as exhausted when the retry budget runs out.

      - `type: "retrying"`

    - `BetaManagedAgentsRetryStatusExhausted object`

      This turn is dead and the session returns to idle. Client may send a new prompt. User messages that the agent has not yet read stay queued for a later turn. If the session has `async_tools` enabled, it can stay `running` with no time limit. The client can send a new prompt before it goes idle, which can end open tool calls. It can also go idle with `requires_action` if a tool call still waits on the client.

      - `type: "exhausted"`

    - `BetaManagedAgentsRetryStatusTerminal object`

      The session encountered a terminal error and will transition to `terminated` state.

      - `type: "terminal"`

### Beta Managed Agents Retry Status Exhausted

- `BetaManagedAgentsRetryStatusExhausted object`

  This turn is dead and the session returns to idle. Client may send a new prompt. User messages that the agent has not yet read stay queued for a later turn. If the session has `async_tools` enabled, it can stay `running` with no time limit. The client can send a new prompt before it goes idle, which can end open tool calls. It can also go idle with `requires_action` if a tool call still waits on the client.

  - `type: "exhausted"`

### Beta Managed Agents Retry Status Retrying

- `BetaManagedAgentsRetryStatusRetrying object`

  The server is retrying automatically. Client should wait; the same error type may fire again as retrying, then once as exhausted when the retry budget runs out.

  - `type: "retrying"`

### Beta Managed Agents Retry Status Terminal

- `BetaManagedAgentsRetryStatusTerminal object`

  The session encountered a terminal error and will transition to `terminated` state.

  - `type: "terminal"`

### Beta Managed Agents Search Result Block

- `BetaManagedAgentsSearchResultBlock object`

  A block containing a web search result.

  - `type: "search_result"`

  - `citations: BetaManagedAgentsSearchResultCitations`

    Citation settings for this search result.

    - `enabled: boolean`

      Whether citations are enabled for this search result.

  - `content: array of BetaManagedAgentsSearchResultContent`

    Array of text content blocks from the search result.

    - `type: "text"`

    - `text: string`

      The text content.

      minLength: 1

  - `source: string`

    The URL source of the search result.

    minLength: 1

  - `title: string`

    The title of the search result.

    minLength: 1

### Beta Managed Agents Search Result Citations

- `BetaManagedAgentsSearchResultCitations object`

  Citation settings for a search result.

  - `enabled: boolean`

    Whether citations are enabled for this search result.

### Beta Managed Agents Search Result Content

- `BetaManagedAgentsSearchResultContent object`

  Text content within a search result.

  - `type: "text"`

  - `text: string`

    The text content.

    minLength: 1

### Beta Managed Agents Send Session Events

- `BetaManagedAgentsSendSessionEvents object`

  Events that were successfully sent to the session.

  - `data: optional array of BetaManagedAgentsUserMessageEvent or BetaManagedAgentsUserInterruptEvent or BetaManagedAgentsUserToolConfirmationEvent or 4 more`

    Sent events

    - `BetaManagedAgentsUserMessageEvent object`

      A user message event in the session conversation.

      - `type: "user.message"`

      - `id: string`

        Unique identifier for this event.

      - `content: array of BetaManagedAgentsTextBlock or BetaManagedAgentsImageBlock or BetaManagedAgentsDocumentBlock or BetaManagedAgentsRedactedBlock`

        Array of content blocks comprising the user message.

        - `BetaManagedAgentsTextBlock object`

          Regular text content.

          - `type: "text"`

          - `text: string`

            The text content.

            minLength: 1

        - `BetaManagedAgentsImageBlock object`

          Image content specified directly as base64 data or as a reference via a URL.

          - `type: "image"`

          - `source: BetaManagedAgentsBase64ImageSource or BetaManagedAgentsURLImageSource or BetaManagedAgentsFileImageSource`

            The source of the image data.

            - `BetaManagedAgentsBase64ImageSource object`

              Base64-encoded image data.

              - `type: "base64"`

              - `data: string`

                Base64-encoded image data.

                minLength: 1

              - `media_type: string`

                MIME type of the image (e.g., "image/png", "image/jpeg", "image/gif", "image/webp").

                minLength: 1

            - `BetaManagedAgentsURLImageSource object`

              Image referenced by URL.

              - `type: "url"`

              - `url: string`

                URL of the image to fetch.

                minLength: 1

            - `BetaManagedAgentsFileImageSource object`

              Image referenced by file ID.

              - `type: "file"`

              - `file_id: string`

                ID of a previously uploaded file.

                minLength: 1

        - `BetaManagedAgentsDocumentBlock object`

          Document content, either specified directly as base64 data, as text, or as a reference via a URL.

          - `type: "document"`

          - `source: BetaManagedAgentsBase64DocumentSource or BetaManagedAgentsPlainTextDocumentSource or BetaManagedAgentsURLDocumentSource or BetaManagedAgentsFileDocumentSource`

            The source of the document data.

            - `BetaManagedAgentsBase64DocumentSource object`

              Base64-encoded document data.

              - `type: "base64"`

              - `data: string`

                Base64-encoded document data.

                minLength: 1

              - `media_type: string`

                MIME type of the document (e.g., "application/pdf").

                minLength: 1

            - `BetaManagedAgentsPlainTextDocumentSource object`

              Plain text document content.

              - `type: "text"`

              - `data: string`

                The plain text content.

                minLength: 1

              - `media_type: "text/plain"`

                MIME type of the text content. Must be "text/plain".

            - `BetaManagedAgentsURLDocumentSource object`

              Document referenced by URL.

              - `type: "url"`

              - `url: string`

                URL of the document to fetch.

                minLength: 1

            - `BetaManagedAgentsFileDocumentSource object`

              Document referenced by file ID.

              - `type: "file"`

              - `file_id: string`

                ID of a previously uploaded file.

                minLength: 1

          - `context: optional string or null`

            Additional context about the document for the model.

          - `title: optional string or null`

            The title of the document.

        - `BetaManagedAgentsRedactedBlock object`

          Placeholder for content withheld by Anthropic model policy.

          - `type: "redacted"`

      - `processed_at: optional string or null`

        Timestamp when the agent finished processing this message.

        format: date-time

    - `BetaManagedAgentsUserInterruptEvent object`

      An interrupt event that pauses agent execution and returns control to the user.

      - `type: "user.interrupt"`

      - `id: string`

        Unique identifier for this event.

      - `processed_at: optional string or null`

        Timestamp when the interrupt was processed.

        format: date-time

      - `session_thread_id: optional string or null`

        If absent, interrupts every non-archived thread in a multiagent session (or the primary alone in a single-agent session). If present, interrupts only the named thread.

    - `BetaManagedAgentsUserToolConfirmationEvent object`

      A tool confirmation event that approves or denies a pending tool execution.

      - `type: "user.tool_confirmation"`

      - `id: string`

        Unique identifier for this event.

      - `result: "allow" or "deny"`

        The confirmation result: 'allow' or 'deny'.

        - `"allow"`

        - `"deny"`

      - `tool_use_id: string`

        The id of the `agent.tool_use`, `agent.mcp_tool_use` or `agent.custom_tool_use` event this confirmation answers. That event has `evaluated_permission` `ask`. A `session.status_idle` [event's](https://platform.claude.com/docs/en/api/beta/sessions/events/list?sdk=http#beta_managed_agents_session_requires_action.event_ids) `stop_reason.event_ids` field can also list the id, but that event can come much later, or never.

      - `deny_message: optional string or null`

        Optional message providing context for a 'deny' decision. Only allowed when result is 'deny'.

        maxLength: 10000

      - `processed_at: optional string or null`

        Timestamp when the confirmation was processed.

        format: date-time

      - `session_thread_id: optional string or null`

        Set by the server to the subagent thread this confirmation was routed to. Omitted when it was routed to the primary thread.

    - `BetaManagedAgentsUserCustomToolResultEvent object`

      Event sent by the client providing the result of a custom tool execution.

      - `type: "user.custom_tool_result"`

      - `id: string`

        Unique identifier for this event.

      - `custom_tool_use_id: string`

        The id of the `agent.custom_tool_use` event this result corresponds to. A `session.status_idle` [event's](https://platform.claude.com/docs/en/api/beta/sessions/events/list?sdk=http#beta_managed_agents_session_requires_action.event_ids) `stop_reason.event_ids` field can also list the id, but that event can come much later, or never.

      - `content: optional array of BetaManagedAgentsTextBlock or BetaManagedAgentsImageBlock or BetaManagedAgentsDocumentBlock or BetaManagedAgentsSearchResultBlock`

        The result content returned by the tool.

        - `BetaManagedAgentsTextBlock object`

          Regular text content.

        - `BetaManagedAgentsImageBlock object`

          Image content specified directly as base64 data or as a reference via a URL.

        - `BetaManagedAgentsDocumentBlock object`

          Document content, either specified directly as base64 data, as text, or as a reference via a URL.

        - `BetaManagedAgentsSearchResultBlock object`

          A block containing a web search result.

          - `type: "search_result"`

          - `citations: BetaManagedAgentsSearchResultCitations`

            Citation settings for this search result.

            - `enabled: boolean`

              Whether citations are enabled for this search result.

          - `content: array of BetaManagedAgentsSearchResultContent`

            Array of text content blocks from the search result.

            - `type: "text"`

            - `text: string`

              The text content.

              minLength: 1

          - `source: string`

            The URL source of the search result.

            minLength: 1

          - `title: string`

            The title of the search result.

            minLength: 1

      - `is_error: optional boolean or null`

        Whether the tool execution resulted in an error.

      - `processed_at: optional string or null`

        Timestamp when this result was processed.

        format: date-time

      - `session_thread_id: optional string or null`

        Set by the server to the subagent thread this result was routed to. Omitted when it was routed to the primary thread.

    - `BetaManagedAgentsUserDefineOutcomeEvent object`

      Echo of a `user.define_outcome` input event. Carries the server-generated `outcome_id` that subsequent `span.outcome_evaluation_*` events reference.

      - `type: "user.define_outcome"`

      - `id: string`

        Unique identifier for this event.

      - `description: string`

        What the agent should produce. Copied from the input event.

      - `max_iterations: number or null`

        Evaluate-then-revise cycles before giving up. Default 3, max 20.

        format: int32

      - `outcome_id: string`

        Server-generated `outc_` ID for this outcome. Referenced by `span.outcome_evaluation_*` events and the session's `outcome_evaluations` list.

      - `processed_at: string`

        Timestamp when the outcome was accepted.

        format: date-time

      - `rubric: BetaManagedAgentsFileRubric or BetaManagedAgentsTextRubric`

        How to grade the outcome. File rubrics are currently resolved to their text content; clients should handle both variants.

        - `BetaManagedAgentsFileRubric object`

          Rubric referenced by a file uploaded via the Files API.

          - `type: "file"`

          - `file_id: string`

            ID of the rubric file.

        - `BetaManagedAgentsTextRubric object`

          Rubric content provided inline as text.

          - `type: "text"`

          - `content: string`

            Rubric content. Plain text or markdown — the grader treats it as freeform text.

    - `BetaManagedAgentsUserToolResultEvent object`

      Event sent by the client providing the result of an agent-toolset tool execution. Only valid on `self_hosted` environments, where sandbox-routed tools are executed by the client rather than the server.

      - `type: "user.tool_result"`

      - `id: string`

        Unique identifier for this event.

      - `tool_use_id: string`

        The id of the `agent.tool_use` event this result corresponds to, which can be found in the last `session.status_idle` [event's](https://platform.claude.com/docs/en/api/beta/sessions/events/list?sdk=http#beta_managed_agents_session_requires_action.event_ids) `stop_reason.event_ids` field. If the session has `async_tools` enabled, the session may never enter the idle state, so watch for `agent.tool_use` events and not session status. Run a call only if its `evaluated_permission` is `allow`, or after a `user.tool_confirmation` allows it.

      - `content: optional array of BetaManagedAgentsTextBlock or BetaManagedAgentsImageBlock or BetaManagedAgentsDocumentBlock or BetaManagedAgentsSearchResultBlock`

        The result content returned by the tool.

        - `BetaManagedAgentsTextBlock object`

          Regular text content.

        - `BetaManagedAgentsImageBlock object`

          Image content specified directly as base64 data or as a reference via a URL.

        - `BetaManagedAgentsDocumentBlock object`

          Document content, either specified directly as base64 data, as text, or as a reference via a URL.

        - `BetaManagedAgentsSearchResultBlock object`

          A block containing a web search result.

      - `is_error: optional boolean or null`

        Whether the tool execution resulted in an error.

      - `processed_at: optional string or null`

        Timestamp when this result was processed.

        format: date-time

      - `session_thread_id: optional string or null`

        Set by the server to the subagent thread this result was routed to. Omitted when it was routed to the primary thread.

    - `BetaManagedAgentsSystemMessageEvent object`

      A mid-conversation system message event. Carries system-role content that is appended to the session as a `role: "system"` turn.

      - `type: "system.message"`

      - `id: string`

        Unique identifier for this event.

      - `content: array of BetaManagedAgentsSystemContentBlock`

        System content blocks. Text-only.

        - `type: "text"`

        - `text: string`

          The text content.

          minLength: 1

      - `processed_at: optional string or null`

        Timestamp when this system message was processed.

        format: date-time

### Beta Managed Agents Session Budget Reached

- `BetaManagedAgentsSessionBudgetReached object`

  The agent stopped because the session's tracked list cost reached its budget, or because its usage includes a model with no list price (which the budget cannot measure). Raise the budget to continue — or, if raising is rejected because a model has no list price, remove the budget.

  - `type: "budget_reached"`

### Beta Managed Agents Session Deleted Event

- `BetaManagedAgentsSessionDeletedEvent object`

  Emitted when a session has been deleted. Terminates any active event stream — no further events will be emitted for this session.

  - `type: "session.deleted"`

  - `id: string`

    Unique identifier for this event.

  - `processed_at: string`

    Timestamp when the session was deleted.

    format: date-time

### Beta Managed Agents Session End Turn

- `BetaManagedAgentsSessionEndTurn object`

  The agent completed its turn naturally and is ready for the next user message.

  - `type: "end_turn"`

### Beta Managed Agents Session Error Event

- `BetaManagedAgentsSessionErrorEvent object`

  An error event indicating a problem occurred during session execution.

  - `type: "session.error"`

  - `id: string`

    Unique identifier for this event.

  - `error: BetaManagedAgentsUnknownErrorObject or BetaManagedAgentsModelOverloadedErrorObject or BetaManagedAgentsModelRateLimitedErrorObject or 17 more`

    - `BetaManagedAgentsUnknownErrorObject object`

      An unknown or unexpected error occurred during session execution. A fallback variant; clients that don't recognize a new error code can match on `retry_status` and `message` alone.

      - `type: "unknown_error"`

      - `message: string`

        Human-readable error description.

      - `retry_status: BetaManagedAgentsRetryStatusRetrying or BetaManagedAgentsRetryStatusExhausted or BetaManagedAgentsRetryStatusTerminal`

        What the client should do next.

        - `BetaManagedAgentsRetryStatusRetrying object`

          The server is retrying automatically. Client should wait; the same error type may fire again as retrying, then once as exhausted when the retry budget runs out.

          - `type: "retrying"`

        - `BetaManagedAgentsRetryStatusExhausted object`

          This turn is dead and the session returns to idle. Client may send a new prompt. User messages that the agent has not yet read stay queued for a later turn. If the session has `async_tools` enabled, it can stay `running` with no time limit. The client can send a new prompt before it goes idle, which can end open tool calls. It can also go idle with `requires_action` if a tool call still waits on the client.

          - `type: "exhausted"`

        - `BetaManagedAgentsRetryStatusTerminal object`

          The session encountered a terminal error and will transition to `terminated` state.

          - `type: "terminal"`

    - `BetaManagedAgentsModelOverloadedErrorObject object`

      The model is currently overloaded. Emitted after automatic retries are exhausted.

      - `type: "model_overloaded_error"`

      - `message: string`

        Human-readable error description.

      - `retry_status: BetaManagedAgentsRetryStatusRetrying or BetaManagedAgentsRetryStatusExhausted or BetaManagedAgentsRetryStatusTerminal`

        What the client should do next.

        - `BetaManagedAgentsRetryStatusRetrying object`

          The server is retrying automatically. Client should wait; the same error type may fire again as retrying, then once as exhausted when the retry budget runs out.

        - `BetaManagedAgentsRetryStatusExhausted object`

          This turn is dead and the session returns to idle. Client may send a new prompt. User messages that the agent has not yet read stay queued for a later turn. If the session has `async_tools` enabled, it can stay `running` with no time limit. The client can send a new prompt before it goes idle, which can end open tool calls. It can also go idle with `requires_action` if a tool call still waits on the client.

        - `BetaManagedAgentsRetryStatusTerminal object`

          The session encountered a terminal error and will transition to `terminated` state.

    - `BetaManagedAgentsModelRateLimitedErrorObject object`

      The model request was rate-limited.

      - `type: "model_rate_limited_error"`

      - `message: string`

        Human-readable error description.

      - `retry_status: BetaManagedAgentsRetryStatusRetrying or BetaManagedAgentsRetryStatusExhausted or BetaManagedAgentsRetryStatusTerminal`

        What the client should do next.

        - `BetaManagedAgentsRetryStatusRetrying object`

          The server is retrying automatically. Client should wait; the same error type may fire again as retrying, then once as exhausted when the retry budget runs out.

        - `BetaManagedAgentsRetryStatusExhausted object`

          This turn is dead and the session returns to idle. Client may send a new prompt. User messages that the agent has not yet read stay queued for a later turn. If the session has `async_tools` enabled, it can stay `running` with no time limit. The client can send a new prompt before it goes idle, which can end open tool calls. It can also go idle with `requires_action` if a tool call still waits on the client.

        - `BetaManagedAgentsRetryStatusTerminal object`

          The session encountered a terminal error and will transition to `terminated` state.

    - `BetaManagedAgentsModelRequestFailedErrorObject object`

      A model request failed for a reason other than overload or rate-limiting.

      - `type: "model_request_failed_error"`

      - `message: string`

        Human-readable error description.

      - `retry_status: BetaManagedAgentsRetryStatusRetrying or BetaManagedAgentsRetryStatusExhausted or BetaManagedAgentsRetryStatusTerminal`

        What the client should do next.

        - `BetaManagedAgentsRetryStatusRetrying object`

          The server is retrying automatically. Client should wait; the same error type may fire again as retrying, then once as exhausted when the retry budget runs out.

        - `BetaManagedAgentsRetryStatusExhausted object`

          This turn is dead and the session returns to idle. Client may send a new prompt. User messages that the agent has not yet read stay queued for a later turn. If the session has `async_tools` enabled, it can stay `running` with no time limit. The client can send a new prompt before it goes idle, which can end open tool calls. It can also go idle with `requires_action` if a tool call still waits on the client.

        - `BetaManagedAgentsRetryStatusTerminal object`

          The session encountered a terminal error and will transition to `terminated` state.

    - `BetaManagedAgentsMCPConnectionFailedErrorObject object`

      Failed to connect to an MCP server.

      - `type: "mcp_connection_failed_error"`

      - `mcp_server_name: string`

        Name of the MCP server that failed to connect.

      - `message: string`

        Human-readable error description.

      - `retry_status: BetaManagedAgentsRetryStatusRetrying or BetaManagedAgentsRetryStatusExhausted or BetaManagedAgentsRetryStatusTerminal`

        What the client should do next.

        - `BetaManagedAgentsRetryStatusRetrying object`

          The server is retrying automatically. Client should wait; the same error type may fire again as retrying, then once as exhausted when the retry budget runs out.

        - `BetaManagedAgentsRetryStatusExhausted object`

          This turn is dead and the session returns to idle. Client may send a new prompt. User messages that the agent has not yet read stay queued for a later turn. If the session has `async_tools` enabled, it can stay `running` with no time limit. The client can send a new prompt before it goes idle, which can end open tool calls. It can also go idle with `requires_action` if a tool call still waits on the client.

        - `BetaManagedAgentsRetryStatusTerminal object`

          The session encountered a terminal error and will transition to `terminated` state.

    - `BetaManagedAgentsMCPAuthenticationFailedErrorObject object`

      Authentication to an MCP server failed.

      - `type: "mcp_authentication_failed_error"`

      - `mcp_server_name: string`

        Name of the MCP server that failed authentication.

      - `message: string`

        Human-readable error description.

      - `retry_status: BetaManagedAgentsRetryStatusRetrying or BetaManagedAgentsRetryStatusExhausted or BetaManagedAgentsRetryStatusTerminal`

        What the client should do next.

        - `BetaManagedAgentsRetryStatusRetrying object`

          The server is retrying automatically. Client should wait; the same error type may fire again as retrying, then once as exhausted when the retry budget runs out.

        - `BetaManagedAgentsRetryStatusExhausted object`

          This turn is dead and the session returns to idle. Client may send a new prompt. User messages that the agent has not yet read stay queued for a later turn. If the session has `async_tools` enabled, it can stay `running` with no time limit. The client can send a new prompt before it goes idle, which can end open tool calls. It can also go idle with `requires_action` if a tool call still waits on the client.

        - `BetaManagedAgentsRetryStatusTerminal object`

          The session encountered a terminal error and will transition to `terminated` state.

    - `BetaManagedAgentsBillingErrorObject object`

      The caller's organization or workspace cannot make model requests — out of credits or spend limit reached. Retrying with the same credentials will not succeed; the caller must resolve the billing state.

      - `type: "billing_error"`

      - `message: string`

        Human-readable error description.

      - `retry_status: BetaManagedAgentsRetryStatusRetrying or BetaManagedAgentsRetryStatusExhausted or BetaManagedAgentsRetryStatusTerminal`

        What the client should do next.

        - `BetaManagedAgentsRetryStatusRetrying object`

          The server is retrying automatically. Client should wait; the same error type may fire again as retrying, then once as exhausted when the retry budget runs out.

        - `BetaManagedAgentsRetryStatusExhausted object`

          This turn is dead and the session returns to idle. Client may send a new prompt. User messages that the agent has not yet read stay queued for a later turn. If the session has `async_tools` enabled, it can stay `running` with no time limit. The client can send a new prompt before it goes idle, which can end open tool calls. It can also go idle with `requires_action` if a tool call still waits on the client.

        - `BetaManagedAgentsRetryStatusTerminal object`

          The session encountered a terminal error and will transition to `terminated` state.

    - `BetaManagedAgentsCredentialHostUnreachableErrorObject object`

      An `environment_variable` credential's `auth.networking.allowed_hosts` includes a host the environment's network policy does not permit.

      - `type: "credential_host_unreachable_error"`

      - `credential_id: string`

        ID of the affected credential.

      - `message: string`

        Human-readable error description.

      - `retry_status: BetaManagedAgentsRetryStatusRetrying or BetaManagedAgentsRetryStatusExhausted or BetaManagedAgentsRetryStatusTerminal`

        What the client should do next.

        - `BetaManagedAgentsRetryStatusRetrying object`

          The server is retrying automatically. Client should wait; the same error type may fire again as retrying, then once as exhausted when the retry budget runs out.

        - `BetaManagedAgentsRetryStatusExhausted object`

          This turn is dead and the session returns to idle. Client may send a new prompt. User messages that the agent has not yet read stay queued for a later turn. If the session has `async_tools` enabled, it can stay `running` with no time limit. The client can send a new prompt before it goes idle, which can end open tool calls. It can also go idle with `requires_action` if a tool call still waits on the client.

        - `BetaManagedAgentsRetryStatusTerminal object`

          The session encountered a terminal error and will transition to `terminated` state.

      - `vault_id: string`

        ID of the vault containing the affected credential.

    - `BetaManagedAgentsToolUseLimitReachedErrorObject object`

      The turn stopped at one of two limits on tool use, not because a request failed. One limit is on tool-use rounds (one model response that calls tools, plus running those tools, is one round). The other is on model responses in a row that each request a single tool call and are cut off by the model's output or context limit before the call is complete. None of those calls runs. `message` states the limit that applied. The thread goes idle with `stop_reason: retries_exhausted` (a child thread then terminates); the next `user.message` starts a new turn. If the session has `async_tools` enabled, the thread can stay `running` first. It can also go idle with `requires_action`, without terminating, if a tool call still waits on the client.

      - `type: "tool_use_limit_reached_error"`

      - `message: string`

        Human-readable error description.

      - `retry_status: BetaManagedAgentsRetryStatusRetrying or BetaManagedAgentsRetryStatusExhausted or BetaManagedAgentsRetryStatusTerminal`

        What the client should do next.

        - `BetaManagedAgentsRetryStatusRetrying object`

          The server is retrying automatically. Client should wait; the same error type may fire again as retrying, then once as exhausted when the retry budget runs out.

        - `BetaManagedAgentsRetryStatusExhausted object`

          This turn is dead and the session returns to idle. Client may send a new prompt. User messages that the agent has not yet read stay queued for a later turn. If the session has `async_tools` enabled, it can stay `running` with no time limit. The client can send a new prompt before it goes idle, which can end open tool calls. It can also go idle with `requires_action` if a tool call still waits on the client.

        - `BetaManagedAgentsRetryStatusTerminal object`

          The session encountered a terminal error and will transition to `terminated` state.

    - `BetaManagedAgentsCompactionLimitReachedErrorObject object`

      The turn stopped because the context was compacted the maximum number of times in a row without the model producing a message or a tool call, not because a request failed. The thread goes idle with `stop_reason: retries_exhausted` (a child thread then terminates); the next `user.message` starts a new turn. If the session has `async_tools` enabled, the thread can stay `running` first. It can also go idle with `requires_action`, without terminating, if a tool call still waits on the client.

      - `type: "compaction_limit_reached_error"`

      - `message: string`

        Human-readable error description.

      - `retry_status: BetaManagedAgentsRetryStatusRetrying or BetaManagedAgentsRetryStatusExhausted or BetaManagedAgentsRetryStatusTerminal`

        What the client should do next.

        - `BetaManagedAgentsRetryStatusRetrying object`

          The server is retrying automatically. Client should wait; the same error type may fire again as retrying, then once as exhausted when the retry budget runs out.

        - `BetaManagedAgentsRetryStatusExhausted object`

          This turn is dead and the session returns to idle. Client may send a new prompt. User messages that the agent has not yet read stay queued for a later turn. If the session has `async_tools` enabled, it can stay `running` with no time limit. The client can send a new prompt before it goes idle, which can end open tool calls. It can also go idle with `requires_action` if a tool call still waits on the client.

        - `BetaManagedAgentsRetryStatusTerminal object`

          The session encountered a terminal error and will transition to `terminated` state.

    - `BetaManagedAgentsRepositoryAuthenticationErrorObject object`

      The repository host rejected the credentials, or required credentials and received none.

      - `type: "repository_authentication_error"`

      - `message: string`

        Human-readable error description.

      - `repository_url: string or null`

        URL of the repository that could not be cloned. Null when it could not be identified.

      - `retry_status: BetaManagedAgentsRetryStatusRetrying or BetaManagedAgentsRetryStatusExhausted or BetaManagedAgentsRetryStatusTerminal`

        What the client should do next. Always `retrying`: the session keeps running without the repository.

        - `BetaManagedAgentsRetryStatusRetrying object`

          The server is retrying automatically. Client should wait; the same error type may fire again as retrying, then once as exhausted when the retry budget runs out.

        - `BetaManagedAgentsRetryStatusExhausted object`

          This turn is dead and the session returns to idle. Client may send a new prompt. User messages that the agent has not yet read stay queued for a later turn. If the session has `async_tools` enabled, it can stay `running` with no time limit. The client can send a new prompt before it goes idle, which can end open tool calls. It can also go idle with `requires_action` if a tool call still waits on the client.

        - `BetaManagedAgentsRetryStatusTerminal object`

          The session encountered a terminal error and will transition to `terminated` state.

    - `BetaManagedAgentsRepositoryForbiddenErrorObject object`

      The repository host refused access to the repository.

      - `type: "repository_forbidden_error"`

      - `message: string`

        Human-readable error description.

      - `repository_url: string or null`

        URL of the repository that could not be cloned. Null when it could not be identified.

      - `retry_status: BetaManagedAgentsRetryStatusRetrying or BetaManagedAgentsRetryStatusExhausted or BetaManagedAgentsRetryStatusTerminal`

        What the client should do next. Always `retrying`: the session keeps running without the repository.

        - `BetaManagedAgentsRetryStatusRetrying object`

          The server is retrying automatically. Client should wait; the same error type may fire again as retrying, then once as exhausted when the retry budget runs out.

        - `BetaManagedAgentsRetryStatusExhausted object`

          This turn is dead and the session returns to idle. Client may send a new prompt. User messages that the agent has not yet read stay queued for a later turn. If the session has `async_tools` enabled, it can stay `running` with no time limit. The client can send a new prompt before it goes idle, which can end open tool calls. It can also go idle with `requires_action` if a tool call still waits on the client.

        - `BetaManagedAgentsRetryStatusTerminal object`

          The session encountered a terminal error and will transition to `terminated` state.

    - `BetaManagedAgentsRepositoryNotFoundErrorObject object`

      The repository host reported the repository as not found.

      - `type: "repository_not_found_error"`

      - `message: string`

        Human-readable error description.

      - `repository_url: string or null`

        URL of the repository that could not be cloned. Null when it could not be identified.

      - `retry_status: BetaManagedAgentsRetryStatusRetrying or BetaManagedAgentsRetryStatusExhausted or BetaManagedAgentsRetryStatusTerminal`

        What the client should do next. Always `retrying`: the session keeps running without the repository.

        - `BetaManagedAgentsRetryStatusRetrying object`

          The server is retrying automatically. Client should wait; the same error type may fire again as retrying, then once as exhausted when the retry budget runs out.

        - `BetaManagedAgentsRetryStatusExhausted object`

          This turn is dead and the session returns to idle. Client may send a new prompt. User messages that the agent has not yet read stay queued for a later turn. If the session has `async_tools` enabled, it can stay `running` with no time limit. The client can send a new prompt before it goes idle, which can end open tool calls. It can also go idle with `requires_action` if a tool call still waits on the client.

        - `BetaManagedAgentsRetryStatusTerminal object`

          The session encountered a terminal error and will transition to `terminated` state.

    - `BetaManagedAgentsRepositoryCheckoutErrorObject object`

      The requested branch or commit does not exist in the repository.

      - `type: "repository_checkout_error"`

      - `message: string`

        Human-readable error description.

      - `repository_url: string or null`

        URL of the repository that could not be cloned. Null when it could not be identified.

      - `retry_status: BetaManagedAgentsRetryStatusRetrying or BetaManagedAgentsRetryStatusExhausted or BetaManagedAgentsRetryStatusTerminal`

        What the client should do next. Always `retrying`: the session keeps running without the repository.

        - `BetaManagedAgentsRetryStatusRetrying object`

          The server is retrying automatically. Client should wait; the same error type may fire again as retrying, then once as exhausted when the retry budget runs out.

        - `BetaManagedAgentsRetryStatusExhausted object`

          This turn is dead and the session returns to idle. Client may send a new prompt. User messages that the agent has not yet read stay queued for a later turn. If the session has `async_tools` enabled, it can stay `running` with no time limit. The client can send a new prompt before it goes idle, which can end open tool calls. It can also go idle with `requires_action` if a tool call still waits on the client.

        - `BetaManagedAgentsRetryStatusTerminal object`

          The session encountered a terminal error and will transition to `terminated` state.

    - `BetaManagedAgentsRepositoryCloneErrorObject object`

      The repository could not be cloned.

      - `type: "repository_clone_error"`

      - `message: string`

        Human-readable error description.

      - `repository_url: string or null`

        URL of the repository that could not be cloned. Null when it could not be identified.

      - `retry_status: BetaManagedAgentsRetryStatusRetrying or BetaManagedAgentsRetryStatusExhausted or BetaManagedAgentsRetryStatusTerminal`

        What the client should do next. Always `retrying`: the session keeps running without the repository.

        - `BetaManagedAgentsRetryStatusRetrying object`

          The server is retrying automatically. Client should wait; the same error type may fire again as retrying, then once as exhausted when the retry budget runs out.

        - `BetaManagedAgentsRetryStatusExhausted object`

          This turn is dead and the session returns to idle. Client may send a new prompt. User messages that the agent has not yet read stay queued for a later turn. If the session has `async_tools` enabled, it can stay `running` with no time limit. The client can send a new prompt before it goes idle, which can end open tool calls. It can also go idle with `requires_action` if a tool call still waits on the client.

        - `BetaManagedAgentsRetryStatusTerminal object`

          The session encountered a terminal error and will transition to `terminated` state.

    - `BetaManagedAgentsMediaDownloadFailedErrorObject object`

      The agent went on without an image or document, because its URL could not be downloaded.

      - `type: "media_download_failed_error"`

      - `content_index: number or null`

        The block's zero-based position in that event's `content`. Null when the position is not known.

        format: int32

      - `event_id: string or null`

        The `id` of the event whose `content` holds the block. Null when the event is not known.

      - `message: string`

        Human-readable error description.

      - `retry_status: BetaManagedAgentsRetryStatusRetrying or BetaManagedAgentsRetryStatusExhausted or BetaManagedAgentsRetryStatusTerminal`

        What the client should do next. Always `retrying`: the session keeps running without the content block.

        - `BetaManagedAgentsRetryStatusRetrying object`

          The server is retrying automatically. Client should wait; the same error type may fire again as retrying, then once as exhausted when the retry budget runs out.

        - `BetaManagedAgentsRetryStatusExhausted object`

          This turn is dead and the session returns to idle. Client may send a new prompt. User messages that the agent has not yet read stay queued for a later turn. If the session has `async_tools` enabled, it can stay `running` with no time limit. The client can send a new prompt before it goes idle, which can end open tool calls. It can also go idle with `requires_action` if a tool call still waits on the client.

        - `BetaManagedAgentsRetryStatusTerminal object`

          The session encountered a terminal error and will transition to `terminated` state.

    - `BetaManagedAgentsMediaProcessingFailedErrorObject object`

      The agent went on without an image or document, because its content could not be read.

      - `type: "media_processing_failed_error"`

      - `content_index: number or null`

        The block's zero-based position in that event's `content`. Null when the position is not known.

        format: int32

      - `event_id: string or null`

        The `id` of the event whose `content` holds the block. Null when the event is not known.

      - `message: string`

        Human-readable error description.

      - `retry_status: BetaManagedAgentsRetryStatusRetrying or BetaManagedAgentsRetryStatusExhausted or BetaManagedAgentsRetryStatusTerminal`

        What the client should do next. Always `retrying`: the session keeps running without the content block.

        - `BetaManagedAgentsRetryStatusRetrying object`

          The server is retrying automatically. Client should wait; the same error type may fire again as retrying, then once as exhausted when the retry budget runs out.

        - `BetaManagedAgentsRetryStatusExhausted object`

          This turn is dead and the session returns to idle. Client may send a new prompt. User messages that the agent has not yet read stay queued for a later turn. If the session has `async_tools` enabled, it can stay `running` with no time limit. The client can send a new prompt before it goes idle, which can end open tool calls. It can also go idle with `requires_action` if a tool call still waits on the client.

        - `BetaManagedAgentsRetryStatusTerminal object`

          The session encountered a terminal error and will transition to `terminated` state.

    - `BetaManagedAgentsImageDimensionsTooLargeErrorObject object`

      The agent went on without an image, because its width or height is over the limit. The limit is lower on a model request with many images.

      - `type: "image_dimensions_too_large_error"`

      - `content_index: number or null`

        The block's zero-based position in that event's `content`. Null when the position is not known.

        format: int32

      - `event_id: string or null`

        The `id` of the event whose `content` holds the block. Null when the event is not known.

      - `message: string`

        Human-readable error description.

      - `retry_status: BetaManagedAgentsRetryStatusRetrying or BetaManagedAgentsRetryStatusExhausted or BetaManagedAgentsRetryStatusTerminal`

        What the client should do next. Always `retrying`: the session keeps running without the content block.

        - `BetaManagedAgentsRetryStatusRetrying object`

          The server is retrying automatically. Client should wait; the same error type may fire again as retrying, then once as exhausted when the retry budget runs out.

        - `BetaManagedAgentsRetryStatusExhausted object`

          This turn is dead and the session returns to idle. Client may send a new prompt. User messages that the agent has not yet read stay queued for a later turn. If the session has `async_tools` enabled, it can stay `running` with no time limit. The client can send a new prompt before it goes idle, which can end open tool calls. It can also go idle with `requires_action` if a tool call still waits on the client.

        - `BetaManagedAgentsRetryStatusTerminal object`

          The session encountered a terminal error and will transition to `terminated` state.

    - `BetaManagedAgentsFileNotFoundErrorObject object`

      The agent went on without an image or document, because its File no longer exists or the session cannot access it.

      - `type: "file_not_found_error"`

      - `content_index: number or null`

        The block's zero-based position in that event's `content`. Null when the position is not known.

        format: int32

      - `event_id: string or null`

        The `id` of the event whose `content` holds the block. Null when the event is not known.

      - `message: string`

        Human-readable error description.

      - `retry_status: BetaManagedAgentsRetryStatusRetrying or BetaManagedAgentsRetryStatusExhausted or BetaManagedAgentsRetryStatusTerminal`

        What the client should do next. Always `retrying`: the session keeps running without the content block.

        - `BetaManagedAgentsRetryStatusRetrying object`

          The server is retrying automatically. Client should wait; the same error type may fire again as retrying, then once as exhausted when the retry budget runs out.

        - `BetaManagedAgentsRetryStatusExhausted object`

          This turn is dead and the session returns to idle. Client may send a new prompt. User messages that the agent has not yet read stay queued for a later turn. If the session has `async_tools` enabled, it can stay `running` with no time limit. The client can send a new prompt before it goes idle, which can end open tool calls. It can also go idle with `requires_action` if a tool call still waits on the client.

        - `BetaManagedAgentsRetryStatusTerminal object`

          The session encountered a terminal error and will transition to `terminated` state.

    - `BetaManagedAgentsMediaRejectedErrorObject object`

      The agent went on without an image or document, because a model request was rejected for a cause that has no type of its own. The image or document may be fine.

      - `type: "media_rejected_error"`

      - `content_index: number or null`

        The block's zero-based position in that event's `content`. Null when the position is not known.

        format: int32

      - `event_id: string or null`

        The `id` of the event whose `content` holds the block. Null when the event is not known.

      - `message: string`

        Human-readable error description.

      - `retry_status: BetaManagedAgentsRetryStatusRetrying or BetaManagedAgentsRetryStatusExhausted or BetaManagedAgentsRetryStatusTerminal`

        What the client should do next. Always `retrying`: the session keeps running without the content block.

        - `BetaManagedAgentsRetryStatusRetrying object`

          The server is retrying automatically. Client should wait; the same error type may fire again as retrying, then once as exhausted when the retry budget runs out.

        - `BetaManagedAgentsRetryStatusExhausted object`

          This turn is dead and the session returns to idle. Client may send a new prompt. User messages that the agent has not yet read stay queued for a later turn. If the session has `async_tools` enabled, it can stay `running` with no time limit. The client can send a new prompt before it goes idle, which can end open tool calls. It can also go idle with `requires_action` if a tool call still waits on the client.

        - `BetaManagedAgentsRetryStatusTerminal object`

          The session encountered a terminal error and will transition to `terminated` state.

  - `processed_at: string`

    Timestamp when the error occurred.

    format: date-time

### Beta Managed Agents Session Event

- `BetaManagedAgentsSessionEvent = BetaManagedAgentsUserMessageEvent or BetaManagedAgentsUserInterruptEvent or BetaManagedAgentsUserToolConfirmationEvent or 39 more`

  Union type for all event types in a session.

  - `BetaManagedAgentsUserMessageEvent object`

    A user message event in the session conversation.

    - `type: "user.message"`

    - `id: string`

      Unique identifier for this event.

    - `content: array of BetaManagedAgentsTextBlock or BetaManagedAgentsImageBlock or BetaManagedAgentsDocumentBlock or BetaManagedAgentsRedactedBlock`

      Array of content blocks comprising the user message.

      - `BetaManagedAgentsTextBlock object`

        Regular text content.

        - `type: "text"`

        - `text: string`

          The text content.

          minLength: 1

      - `BetaManagedAgentsImageBlock object`

        Image content specified directly as base64 data or as a reference via a URL.

        - `type: "image"`

        - `source: BetaManagedAgentsBase64ImageSource or BetaManagedAgentsURLImageSource or BetaManagedAgentsFileImageSource`

          The source of the image data.

          - `BetaManagedAgentsBase64ImageSource object`

            Base64-encoded image data.

            - `type: "base64"`

            - `data: string`

              Base64-encoded image data.

              minLength: 1

            - `media_type: string`

              MIME type of the image (e.g., "image/png", "image/jpeg", "image/gif", "image/webp").

              minLength: 1

          - `BetaManagedAgentsURLImageSource object`

            Image referenced by URL.

            - `type: "url"`

            - `url: string`

              URL of the image to fetch.

              minLength: 1

          - `BetaManagedAgentsFileImageSource object`

            Image referenced by file ID.

            - `type: "file"`

            - `file_id: string`

              ID of a previously uploaded file.

              minLength: 1

      - `BetaManagedAgentsDocumentBlock object`

        Document content, either specified directly as base64 data, as text, or as a reference via a URL.

        - `type: "document"`

        - `source: BetaManagedAgentsBase64DocumentSource or BetaManagedAgentsPlainTextDocumentSource or BetaManagedAgentsURLDocumentSource or BetaManagedAgentsFileDocumentSource`

          The source of the document data.

          - `BetaManagedAgentsBase64DocumentSource object`

            Base64-encoded document data.

            - `type: "base64"`

            - `data: string`

              Base64-encoded document data.

              minLength: 1

            - `media_type: string`

              MIME type of the document (e.g., "application/pdf").

              minLength: 1

          - `BetaManagedAgentsPlainTextDocumentSource object`

            Plain text document content.

            - `type: "text"`

            - `data: string`

              The plain text content.

              minLength: 1

            - `media_type: "text/plain"`

              MIME type of the text content. Must be "text/plain".

          - `BetaManagedAgentsURLDocumentSource object`

            Document referenced by URL.

            - `type: "url"`

            - `url: string`

              URL of the document to fetch.

              minLength: 1

          - `BetaManagedAgentsFileDocumentSource object`

            Document referenced by file ID.

            - `type: "file"`

            - `file_id: string`

              ID of a previously uploaded file.

              minLength: 1

        - `context: optional string or null`

          Additional context about the document for the model.

        - `title: optional string or null`

          The title of the document.

      - `BetaManagedAgentsRedactedBlock object`

        Placeholder for content withheld by Anthropic model policy.

        - `type: "redacted"`

    - `processed_at: optional string or null`

      Timestamp when the agent finished processing this message.

      format: date-time

  - `BetaManagedAgentsUserInterruptEvent object`

    An interrupt event that pauses agent execution and returns control to the user.

    - `type: "user.interrupt"`

    - `id: string`

      Unique identifier for this event.

    - `processed_at: optional string or null`

      Timestamp when the interrupt was processed.

      format: date-time

    - `session_thread_id: optional string or null`

      If absent, interrupts every non-archived thread in a multiagent session (or the primary alone in a single-agent session). If present, interrupts only the named thread.

  - `BetaManagedAgentsUserToolConfirmationEvent object`

    A tool confirmation event that approves or denies a pending tool execution.

    - `type: "user.tool_confirmation"`

    - `id: string`

      Unique identifier for this event.

    - `result: "allow" or "deny"`

      The confirmation result: 'allow' or 'deny'.

      - `"allow"`

      - `"deny"`

    - `tool_use_id: string`

      The id of the `agent.tool_use`, `agent.mcp_tool_use` or `agent.custom_tool_use` event this confirmation answers. That event has `evaluated_permission` `ask`. A `session.status_idle` [event's](https://platform.claude.com/docs/en/api/beta/sessions/events/list?sdk=http#beta_managed_agents_session_requires_action.event_ids) `stop_reason.event_ids` field can also list the id, but that event can come much later, or never.

    - `deny_message: optional string or null`

      Optional message providing context for a 'deny' decision. Only allowed when result is 'deny'.

      maxLength: 10000

    - `processed_at: optional string or null`

      Timestamp when the confirmation was processed.

      format: date-time

    - `session_thread_id: optional string or null`

      Set by the server to the subagent thread this confirmation was routed to. Omitted when it was routed to the primary thread.

  - `BetaManagedAgentsUserCustomToolResultEvent object`

    Event sent by the client providing the result of a custom tool execution.

    - `type: "user.custom_tool_result"`

    - `id: string`

      Unique identifier for this event.

    - `custom_tool_use_id: string`

      The id of the `agent.custom_tool_use` event this result corresponds to. A `session.status_idle` [event's](https://platform.claude.com/docs/en/api/beta/sessions/events/list?sdk=http#beta_managed_agents_session_requires_action.event_ids) `stop_reason.event_ids` field can also list the id, but that event can come much later, or never.

    - `content: optional array of BetaManagedAgentsTextBlock or BetaManagedAgentsImageBlock or BetaManagedAgentsDocumentBlock or BetaManagedAgentsSearchResultBlock`

      The result content returned by the tool.

      - `BetaManagedAgentsTextBlock object`

        Regular text content.

      - `BetaManagedAgentsImageBlock object`

        Image content specified directly as base64 data or as a reference via a URL.

      - `BetaManagedAgentsDocumentBlock object`

        Document content, either specified directly as base64 data, as text, or as a reference via a URL.

      - `BetaManagedAgentsSearchResultBlock object`

        A block containing a web search result.

        - `type: "search_result"`

        - `citations: BetaManagedAgentsSearchResultCitations`

          Citation settings for this search result.

          - `enabled: boolean`

            Whether citations are enabled for this search result.

        - `content: array of BetaManagedAgentsSearchResultContent`

          Array of text content blocks from the search result.

          - `type: "text"`

          - `text: string`

            The text content.

            minLength: 1

        - `source: string`

          The URL source of the search result.

          minLength: 1

        - `title: string`

          The title of the search result.

          minLength: 1

    - `is_error: optional boolean or null`

      Whether the tool execution resulted in an error.

    - `processed_at: optional string or null`

      Timestamp when this result was processed.

      format: date-time

    - `session_thread_id: optional string or null`

      Set by the server to the subagent thread this result was routed to. Omitted when it was routed to the primary thread.

  - `BetaManagedAgentsAgentCustomToolUseEvent object`

    Event emitted when the agent calls a custom tool. When `evaluated_permission` is present, act on it as soon as this event arrives, without waiting for `session.status_idle`: on `allow`, run the tool and send `user.custom_tool_result`; on `ask`, send `user.tool_confirmation`; on `deny`, do not run the tool. The session stays `running` while it has other work to do, so an idle event for this call can come much later, or never. When `evaluated_permission` is absent, no decision is shown and the server may have refused the call: run it only once a `session.status_idle` lists its id in `stop_reason.event_ids`, even if that takes a long time or never happens. In either case, the server can close a call before the client answers it, for example at an interrupt: a result for this event's id that the client did not send then appears on the thread that made the call. The call is then over: do not start the tool, stop it if it is running, and send nothing more for this id.

    - `type: "agent.custom_tool_use"`

    - `id: string`

      Unique identifier for this event.

    - `input: map[unknown]`

      Input parameters for the tool call.

    - `name: string`

      Name of the custom tool being called.

    - `processed_at: string`

      Timestamp when this tool use was processed.

      format: date-time

    - `evaluated_permission: optional BetaManagedAgentsAgentEvaluatedPermission`

      The server's permission decision for this call. allow: the call waits for the client to run the tool and send `user.custom_tool_result`. ask: the call waits for a `user.tool_confirmation` naming this event's id; if the client allows the call, it then runs the tool and sends `user.custom_tool_result` for the same id, and no new `agent.custom_tool_use` event comes for it. deny: the call is not for the client to run; the server closes it with an error result itself, and any result the client sends for this id has no effect. Can be absent, for example on events recorded before custom tools carried a permission policy. An absent value is not a decision, and the server may have refused the call: run such a call only once a `session.status_idle` lists its id in `stop_reason.event_ids`. If `evaluated_permission` is present, do not wait for an idle event.

      - `"allow"`

      - `"ask"`

      - `"deny"`

    - `evaluation: optional BetaManagedAgentsAgentToolEvaluation`

      Which resolved permission_policy produced evaluated_permission: always_allow, always_ask, or auto (with the server's per-invocation judgement). Absent when evaluated_permission is absent, and when the server refused the call before any policy applied (for example, the tool was removed from the session); such a refusal has evaluated_permission deny.

      - `BetaManagedAgentsAgentToolEvaluationAlwaysAllow object`

        The resolved permission_policy was always_allow; accompanies evaluated_permission "allow".

        - `type: "always_allow"`

      - `BetaManagedAgentsAgentToolEvaluationAlwaysAsk object`

        The resolved permission_policy was always_ask; accompanies evaluated_permission "ask".

        - `type: "always_ask"`

      - `BetaManagedAgentsAgentToolEvaluationAuto object`

        The resolved permission_policy was auto: the server judged this invocation individually.

        - `type: "auto"`

        - `evaluated_permission: BetaManagedAgentsAgentAutoEvaluatedPermission`

          The server's judgement for this invocation.

          - `BetaManagedAgentsAgentAutoEvaluatedPermissionAllow object`

            The server judged the invocation safe to execute without client approval.

            - `type: "allow"`

          - `BetaManagedAgentsAgentAutoEvaluatedPermissionAsk object`

            The server reached no judgement; the invocation is held for client approval.

            - `type: "ask"`

            - `reason_code: string`

              The judgement's grounds in registry-bound terms, for client branching and audit rather than end-user display. Open registry; currently "indeterminate" (no judgement was reached). Clients must tolerate values outside this set.

              maxLength: 64

          - `BetaManagedAgentsAgentAutoEvaluatedPermissionDeny object`

            The server judged the invocation high-risk, or reached no judgement and did not hold it for client approval (for example, because the organization is out of credits or has reached a spend limit): it is not executed, and an error tool result is appended in its place.

            - `type: "deny"`

            - `reason_code: string`

              The judgement's grounds in registry-bound terms. Open registry; currently "high_risk" (judged high-risk; the call does not run) and "indeterminate" (no judgement was reached; the call does not run). Clients must tolerate values outside this set.

              maxLength: 64

    - `session_thread_id: optional string or null`

      When set, this event was cross-posted from a subagent's thread to surface its custom tool use on the primary thread's stream. Empty on the thread's own events. Informational only: the server routes the matching `user.custom_tool_result` by `custom_tool_use_id`, so clients do not send it back.

  - `BetaManagedAgentsAgentMessageEvent object`

    An agent response event in the session conversation.

    - `type: "agent.message"`

    - `id: string`

      Unique identifier for this event.

    - `content: array of BetaManagedAgentsTextBlock or BetaManagedAgentsRedactedBlock`

      Array of text blocks comprising the agent response.

      - `BetaManagedAgentsTextBlock object`

        Regular text content.

      - `BetaManagedAgentsRedactedBlock object`

        Placeholder for content withheld by Anthropic model policy.

    - `processed_at: string`

      Timestamp when this response was generated.

      format: date-time

  - `BetaManagedAgentsAgentThinkingEvent object`

    Indicates the agent is making forward progress via extended thinking. A progress signal, not a content carrier.

    - `type: "agent.thinking"`

    - `id: string`

      Unique identifier for this event.

    - `processed_at: string`

      Timestamp when this thinking was produced.

      format: date-time

  - `BetaManagedAgentsAgentMCPToolUseEvent object`

    Event emitted when the agent invokes a tool provided by an MCP server.

    - `type: "agent.mcp_tool_use"`

    - `id: string`

      Unique identifier for this event.

    - `input: map[unknown]`

      Input parameters for the tool call.

    - `mcp_server_name: string`

      Name of the MCP server providing the tool.

    - `name: string`

      Name of the MCP tool being used.

    - `processed_at: string`

      Timestamp when this event was processed.

      format: date-time

    - `evaluated_permission: optional BetaManagedAgentsAgentEvaluatedPermission`

      The evaluated permission policy for this tool invocation.

    - `evaluation: optional BetaManagedAgentsAgentToolEvaluation`

      Which resolved permission_policy produced evaluated_permission: always_allow, always_ask, or auto (with the server's per-invocation judgement). Absent only when the server refused the call before any policy applied (for example, the named tool is not enabled in the session); such a refusal has evaluated_permission deny. An event recorded before this field existed reads as the arm its evaluated_permission implies (always_allow for allow, always_ask for ask).

    - `session_thread_id: optional string or null`

      When set, this event was cross-posted from a subagent's thread to surface its permission request on the primary thread's stream. Empty on the thread's own events. Informational only: the server routes the matching `user.tool_confirmation` by `tool_use_id`, so clients do not send it back.

  - `BetaManagedAgentsAgentMCPToolResultEvent object`

    Event representing the result of an MCP tool execution.

    - `type: "agent.mcp_tool_result"`

    - `id: string`

      Unique identifier for this event.

    - `mcp_tool_use_id: string`

      The id of the `agent.mcp_tool_use` event this result corresponds to.

    - `processed_at: string`

      Timestamp when this event was processed.

      format: date-time

    - `content: optional array of BetaManagedAgentsTextBlock or BetaManagedAgentsImageBlock or BetaManagedAgentsDocumentBlock or BetaManagedAgentsSearchResultBlock`

      The result content returned by the tool.

      - `BetaManagedAgentsTextBlock object`

        Regular text content.

      - `BetaManagedAgentsImageBlock object`

        Image content specified directly as base64 data or as a reference via a URL.

      - `BetaManagedAgentsDocumentBlock object`

        Document content, either specified directly as base64 data, as text, or as a reference via a URL.

      - `BetaManagedAgentsSearchResultBlock object`

        A block containing a web search result.

    - `is_error: optional boolean or null`

      Whether the tool execution resulted in an error.

  - `BetaManagedAgentsAgentToolUseEvent object`

    Event emitted when the agent invokes a built-in agent tool.

    - `type: "agent.tool_use"`

    - `id: string`

      Unique identifier for this event.

    - `input: map[unknown]`

      Input parameters for the tool call.

    - `name: string`

      Name of the agent tool being used.

    - `processed_at: string`

      Timestamp when this event was processed.

      format: date-time

    - `evaluated_permission: optional BetaManagedAgentsAgentEvaluatedPermission`

      The evaluated permission policy for this tool invocation.

    - `evaluation: optional BetaManagedAgentsAgentToolEvaluation`

      Which resolved permission_policy produced evaluated_permission: always_allow, always_ask, or auto (with the server's per-invocation judgement). Absent only when the server refused the call before any policy applied (for example, the named tool is not enabled in the session); such a refusal has evaluated_permission deny. An event recorded before this field existed reads as the arm its evaluated_permission implies (always_allow for allow, always_ask for ask).

    - `session_thread_id: optional string or null`

      When set, this event was cross-posted from a subagent's thread to surface its permission request on the primary thread's stream. Empty on the thread's own events. Informational only: the server routes the matching `user.tool_confirmation` or `user.tool_result` by `tool_use_id`, so clients do not send it back.

  - `BetaManagedAgentsAgentToolResultEvent object`

    Event representing the result of an agent tool execution.

    - `type: "agent.tool_result"`

    - `id: string`

      Unique identifier for this event.

    - `processed_at: string`

      Timestamp when this event was processed.

      format: date-time

    - `tool_use_id: string`

      The id of the `agent.tool_use` event this result corresponds to.

    - `content: optional array of BetaManagedAgentsTextBlock or BetaManagedAgentsImageBlock or BetaManagedAgentsDocumentBlock or BetaManagedAgentsSearchResultBlock`

      The result content returned by the tool.

      - `BetaManagedAgentsTextBlock object`

        Regular text content.

      - `BetaManagedAgentsImageBlock object`

        Image content specified directly as base64 data or as a reference via a URL.

      - `BetaManagedAgentsDocumentBlock object`

        Document content, either specified directly as base64 data, as text, or as a reference via a URL.

      - `BetaManagedAgentsSearchResultBlock object`

        A block containing a web search result.

    - `is_error: optional boolean or null`

      Whether the tool execution resulted in an error.

  - `BetaManagedAgentsAgentThreadMessageReceivedEvent object`

    Delivery event written to the target thread's input stream when an agent-to-agent message arrives.

    - `type: "agent.thread_message_received"`

    - `id: string`

      Unique identifier for this event.

    - `content: array of BetaManagedAgentsTextBlock or BetaManagedAgentsImageBlock or BetaManagedAgentsDocumentBlock or BetaManagedAgentsRedactedBlock`

      Message content blocks.

      - `BetaManagedAgentsTextBlock object`

        Regular text content.

      - `BetaManagedAgentsImageBlock object`

        Image content specified directly as base64 data or as a reference via a URL.

      - `BetaManagedAgentsDocumentBlock object`

        Document content, either specified directly as base64 data, as text, or as a reference via a URL.

      - `BetaManagedAgentsRedactedBlock object`

        Placeholder for content withheld by Anthropic model policy.

    - `from_session_thread_id: string`

      Public `sthr_` ID of the thread that sent the message.

    - `processed_at: string`

      Timestamp when the message was received.

      format: date-time

    - `from_agent_name: optional string or null`

      Name of the callable agent this message came from. Absent when received from the primary agent.

  - `BetaManagedAgentsAgentThreadMessageSentEvent object`

    Observability event emitted to the sender's output stream when an agent-to-agent message is sent.

    - `type: "agent.thread_message_sent"`

    - `id: string`

      Unique identifier for this event.

    - `content: array of BetaManagedAgentsTextBlock or BetaManagedAgentsImageBlock or BetaManagedAgentsDocumentBlock or BetaManagedAgentsRedactedBlock`

      Message content blocks.

      - `BetaManagedAgentsTextBlock object`

        Regular text content.

      - `BetaManagedAgentsImageBlock object`

        Image content specified directly as base64 data or as a reference via a URL.

      - `BetaManagedAgentsDocumentBlock object`

        Document content, either specified directly as base64 data, as text, or as a reference via a URL.

      - `BetaManagedAgentsRedactedBlock object`

        Placeholder for content withheld by Anthropic model policy.

    - `processed_at: string`

      Timestamp when the message was sent.

      format: date-time

    - `to_session_thread_id: string`

      Public `sthr_` ID of the thread the message was sent to.

    - `to_agent_name: optional string or null`

      Name of the callable agent this message was sent to. Absent when sent to the primary agent.

  - `BetaManagedAgentsAgentThreadContextCompactedEvent object`

    Indicates that context compaction (summarization) occurred during the session.

    - `type: "agent.thread_context_compacted"`

    - `id: string`

      Unique identifier for this event.

    - `processed_at: string`

      Timestamp when compaction was processed.

      format: date-time

  - `BetaManagedAgentsSessionErrorEvent object`

    An error event indicating a problem occurred during session execution.

    - `type: "session.error"`

    - `id: string`

      Unique identifier for this event.

    - `error: BetaManagedAgentsUnknownErrorObject or BetaManagedAgentsModelOverloadedErrorObject or BetaManagedAgentsModelRateLimitedErrorObject or 17 more`

      - `BetaManagedAgentsUnknownErrorObject object`

        An unknown or unexpected error occurred during session execution. A fallback variant; clients that don't recognize a new error code can match on `retry_status` and `message` alone.

        - `type: "unknown_error"`

        - `message: string`

          Human-readable error description.

        - `retry_status: BetaManagedAgentsRetryStatusRetrying or BetaManagedAgentsRetryStatusExhausted or BetaManagedAgentsRetryStatusTerminal`

          What the client should do next.

          - `BetaManagedAgentsRetryStatusRetrying object`

            The server is retrying automatically. Client should wait; the same error type may fire again as retrying, then once as exhausted when the retry budget runs out.

            - `type: "retrying"`

          - `BetaManagedAgentsRetryStatusExhausted object`

            This turn is dead and the session returns to idle. Client may send a new prompt. User messages that the agent has not yet read stay queued for a later turn. If the session has `async_tools` enabled, it can stay `running` with no time limit. The client can send a new prompt before it goes idle, which can end open tool calls. It can also go idle with `requires_action` if a tool call still waits on the client.

            - `type: "exhausted"`

          - `BetaManagedAgentsRetryStatusTerminal object`

            The session encountered a terminal error and will transition to `terminated` state.

            - `type: "terminal"`

      - `BetaManagedAgentsModelOverloadedErrorObject object`

        The model is currently overloaded. Emitted after automatic retries are exhausted.

        - `type: "model_overloaded_error"`

        - `message: string`

          Human-readable error description.

        - `retry_status: BetaManagedAgentsRetryStatusRetrying or BetaManagedAgentsRetryStatusExhausted or BetaManagedAgentsRetryStatusTerminal`

          What the client should do next.

          - `BetaManagedAgentsRetryStatusRetrying object`

            The server is retrying automatically. Client should wait; the same error type may fire again as retrying, then once as exhausted when the retry budget runs out.

          - `BetaManagedAgentsRetryStatusExhausted object`

            This turn is dead and the session returns to idle. Client may send a new prompt. User messages that the agent has not yet read stay queued for a later turn. If the session has `async_tools` enabled, it can stay `running` with no time limit. The client can send a new prompt before it goes idle, which can end open tool calls. It can also go idle with `requires_action` if a tool call still waits on the client.

          - `BetaManagedAgentsRetryStatusTerminal object`

            The session encountered a terminal error and will transition to `terminated` state.

      - `BetaManagedAgentsModelRateLimitedErrorObject object`

        The model request was rate-limited.

        - `type: "model_rate_limited_error"`

        - `message: string`

          Human-readable error description.

        - `retry_status: BetaManagedAgentsRetryStatusRetrying or BetaManagedAgentsRetryStatusExhausted or BetaManagedAgentsRetryStatusTerminal`

          What the client should do next.

          - `BetaManagedAgentsRetryStatusRetrying object`

            The server is retrying automatically. Client should wait; the same error type may fire again as retrying, then once as exhausted when the retry budget runs out.

          - `BetaManagedAgentsRetryStatusExhausted object`

            This turn is dead and the session returns to idle. Client may send a new prompt. User messages that the agent has not yet read stay queued for a later turn. If the session has `async_tools` enabled, it can stay `running` with no time limit. The client can send a new prompt before it goes idle, which can end open tool calls. It can also go idle with `requires_action` if a tool call still waits on the client.

          - `BetaManagedAgentsRetryStatusTerminal object`

            The session encountered a terminal error and will transition to `terminated` state.

      - `BetaManagedAgentsModelRequestFailedErrorObject object`

        A model request failed for a reason other than overload or rate-limiting.

        - `type: "model_request_failed_error"`

        - `message: string`

          Human-readable error description.

        - `retry_status: BetaManagedAgentsRetryStatusRetrying or BetaManagedAgentsRetryStatusExhausted or BetaManagedAgentsRetryStatusTerminal`

          What the client should do next.

          - `BetaManagedAgentsRetryStatusRetrying object`

            The server is retrying automatically. Client should wait; the same error type may fire again as retrying, then once as exhausted when the retry budget runs out.

          - `BetaManagedAgentsRetryStatusExhausted object`

            This turn is dead and the session returns to idle. Client may send a new prompt. User messages that the agent has not yet read stay queued for a later turn. If the session has `async_tools` enabled, it can stay `running` with no time limit. The client can send a new prompt before it goes idle, which can end open tool calls. It can also go idle with `requires_action` if a tool call still waits on the client.

          - `BetaManagedAgentsRetryStatusTerminal object`

            The session encountered a terminal error and will transition to `terminated` state.

      - `BetaManagedAgentsMCPConnectionFailedErrorObject object`

        Failed to connect to an MCP server.

        - `type: "mcp_connection_failed_error"`

        - `mcp_server_name: string`

          Name of the MCP server that failed to connect.

        - `message: string`

          Human-readable error description.

        - `retry_status: BetaManagedAgentsRetryStatusRetrying or BetaManagedAgentsRetryStatusExhausted or BetaManagedAgentsRetryStatusTerminal`

          What the client should do next.

          - `BetaManagedAgentsRetryStatusRetrying object`

            The server is retrying automatically. Client should wait; the same error type may fire again as retrying, then once as exhausted when the retry budget runs out.

          - `BetaManagedAgentsRetryStatusExhausted object`

            This turn is dead and the session returns to idle. Client may send a new prompt. User messages that the agent has not yet read stay queued for a later turn. If the session has `async_tools` enabled, it can stay `running` with no time limit. The client can send a new prompt before it goes idle, which can end open tool calls. It can also go idle with `requires_action` if a tool call still waits on the client.

          - `BetaManagedAgentsRetryStatusTerminal object`

            The session encountered a terminal error and will transition to `terminated` state.

      - `BetaManagedAgentsMCPAuthenticationFailedErrorObject object`

        Authentication to an MCP server failed.

        - `type: "mcp_authentication_failed_error"`

        - `mcp_server_name: string`

          Name of the MCP server that failed authentication.

        - `message: string`

          Human-readable error description.

        - `retry_status: BetaManagedAgentsRetryStatusRetrying or BetaManagedAgentsRetryStatusExhausted or BetaManagedAgentsRetryStatusTerminal`

          What the client should do next.

          - `BetaManagedAgentsRetryStatusRetrying object`

            The server is retrying automatically. Client should wait; the same error type may fire again as retrying, then once as exhausted when the retry budget runs out.

          - `BetaManagedAgentsRetryStatusExhausted object`

            This turn is dead and the session returns to idle. Client may send a new prompt. User messages that the agent has not yet read stay queued for a later turn. If the session has `async_tools` enabled, it can stay `running` with no time limit. The client can send a new prompt before it goes idle, which can end open tool calls. It can also go idle with `requires_action` if a tool call still waits on the client.

          - `BetaManagedAgentsRetryStatusTerminal object`

            The session encountered a terminal error and will transition to `terminated` state.

      - `BetaManagedAgentsBillingErrorObject object`

        The caller's organization or workspace cannot make model requests — out of credits or spend limit reached. Retrying with the same credentials will not succeed; the caller must resolve the billing state.

        - `type: "billing_error"`

        - `message: string`

          Human-readable error description.

        - `retry_status: BetaManagedAgentsRetryStatusRetrying or BetaManagedAgentsRetryStatusExhausted or BetaManagedAgentsRetryStatusTerminal`

          What the client should do next.

          - `BetaManagedAgentsRetryStatusRetrying object`

            The server is retrying automatically. Client should wait; the same error type may fire again as retrying, then once as exhausted when the retry budget runs out.

          - `BetaManagedAgentsRetryStatusExhausted object`

            This turn is dead and the session returns to idle. Client may send a new prompt. User messages that the agent has not yet read stay queued for a later turn. If the session has `async_tools` enabled, it can stay `running` with no time limit. The client can send a new prompt before it goes idle, which can end open tool calls. It can also go idle with `requires_action` if a tool call still waits on the client.

          - `BetaManagedAgentsRetryStatusTerminal object`

            The session encountered a terminal error and will transition to `terminated` state.

      - `BetaManagedAgentsCredentialHostUnreachableErrorObject object`

        An `environment_variable` credential's `auth.networking.allowed_hosts` includes a host the environment's network policy does not permit.

        - `type: "credential_host_unreachable_error"`

        - `credential_id: string`

          ID of the affected credential.

        - `message: string`

          Human-readable error description.

        - `retry_status: BetaManagedAgentsRetryStatusRetrying or BetaManagedAgentsRetryStatusExhausted or BetaManagedAgentsRetryStatusTerminal`

          What the client should do next.

          - `BetaManagedAgentsRetryStatusRetrying object`

            The server is retrying automatically. Client should wait; the same error type may fire again as retrying, then once as exhausted when the retry budget runs out.

          - `BetaManagedAgentsRetryStatusExhausted object`

            This turn is dead and the session returns to idle. Client may send a new prompt. User messages that the agent has not yet read stay queued for a later turn. If the session has `async_tools` enabled, it can stay `running` with no time limit. The client can send a new prompt before it goes idle, which can end open tool calls. It can also go idle with `requires_action` if a tool call still waits on the client.

          - `BetaManagedAgentsRetryStatusTerminal object`

            The session encountered a terminal error and will transition to `terminated` state.

        - `vault_id: string`

          ID of the vault containing the affected credential.

      - `BetaManagedAgentsToolUseLimitReachedErrorObject object`

        The turn stopped at one of two limits on tool use, not because a request failed. One limit is on tool-use rounds (one model response that calls tools, plus running those tools, is one round). The other is on model responses in a row that each request a single tool call and are cut off by the model's output or context limit before the call is complete. None of those calls runs. `message` states the limit that applied. The thread goes idle with `stop_reason: retries_exhausted` (a child thread then terminates); the next `user.message` starts a new turn. If the session has `async_tools` enabled, the thread can stay `running` first. It can also go idle with `requires_action`, without terminating, if a tool call still waits on the client.

        - `type: "tool_use_limit_reached_error"`

        - `message: string`

          Human-readable error description.

        - `retry_status: BetaManagedAgentsRetryStatusRetrying or BetaManagedAgentsRetryStatusExhausted or BetaManagedAgentsRetryStatusTerminal`

          What the client should do next.

          - `BetaManagedAgentsRetryStatusRetrying object`

            The server is retrying automatically. Client should wait; the same error type may fire again as retrying, then once as exhausted when the retry budget runs out.

          - `BetaManagedAgentsRetryStatusExhausted object`

            This turn is dead and the session returns to idle. Client may send a new prompt. User messages that the agent has not yet read stay queued for a later turn. If the session has `async_tools` enabled, it can stay `running` with no time limit. The client can send a new prompt before it goes idle, which can end open tool calls. It can also go idle with `requires_action` if a tool call still waits on the client.

          - `BetaManagedAgentsRetryStatusTerminal object`

            The session encountered a terminal error and will transition to `terminated` state.

      - `BetaManagedAgentsCompactionLimitReachedErrorObject object`

        The turn stopped because the context was compacted the maximum number of times in a row without the model producing a message or a tool call, not because a request failed. The thread goes idle with `stop_reason: retries_exhausted` (a child thread then terminates); the next `user.message` starts a new turn. If the session has `async_tools` enabled, the thread can stay `running` first. It can also go idle with `requires_action`, without terminating, if a tool call still waits on the client.

        - `type: "compaction_limit_reached_error"`

        - `message: string`

          Human-readable error description.

        - `retry_status: BetaManagedAgentsRetryStatusRetrying or BetaManagedAgentsRetryStatusExhausted or BetaManagedAgentsRetryStatusTerminal`

          What the client should do next.

          - `BetaManagedAgentsRetryStatusRetrying object`

            The server is retrying automatically. Client should wait; the same error type may fire again as retrying, then once as exhausted when the retry budget runs out.

          - `BetaManagedAgentsRetryStatusExhausted object`

            This turn is dead and the session returns to idle. Client may send a new prompt. User messages that the agent has not yet read stay queued for a later turn. If the session has `async_tools` enabled, it can stay `running` with no time limit. The client can send a new prompt before it goes idle, which can end open tool calls. It can also go idle with `requires_action` if a tool call still waits on the client.

          - `BetaManagedAgentsRetryStatusTerminal object`

            The session encountered a terminal error and will transition to `terminated` state.

      - `BetaManagedAgentsRepositoryAuthenticationErrorObject object`

        The repository host rejected the credentials, or required credentials and received none.

        - `type: "repository_authentication_error"`

        - `message: string`

          Human-readable error description.

        - `repository_url: string or null`

          URL of the repository that could not be cloned. Null when it could not be identified.

        - `retry_status: BetaManagedAgentsRetryStatusRetrying or BetaManagedAgentsRetryStatusExhausted or BetaManagedAgentsRetryStatusTerminal`

          What the client should do next. Always `retrying`: the session keeps running without the repository.

          - `BetaManagedAgentsRetryStatusRetrying object`

            The server is retrying automatically. Client should wait; the same error type may fire again as retrying, then once as exhausted when the retry budget runs out.

          - `BetaManagedAgentsRetryStatusExhausted object`

            This turn is dead and the session returns to idle. Client may send a new prompt. User messages that the agent has not yet read stay queued for a later turn. If the session has `async_tools` enabled, it can stay `running` with no time limit. The client can send a new prompt before it goes idle, which can end open tool calls. It can also go idle with `requires_action` if a tool call still waits on the client.

          - `BetaManagedAgentsRetryStatusTerminal object`

            The session encountered a terminal error and will transition to `terminated` state.

      - `BetaManagedAgentsRepositoryForbiddenErrorObject object`

        The repository host refused access to the repository.

        - `type: "repository_forbidden_error"`

        - `message: string`

          Human-readable error description.

        - `repository_url: string or null`

          URL of the repository that could not be cloned. Null when it could not be identified.

        - `retry_status: BetaManagedAgentsRetryStatusRetrying or BetaManagedAgentsRetryStatusExhausted or BetaManagedAgentsRetryStatusTerminal`

          What the client should do next. Always `retrying`: the session keeps running without the repository.

          - `BetaManagedAgentsRetryStatusRetrying object`

            The server is retrying automatically. Client should wait; the same error type may fire again as retrying, then once as exhausted when the retry budget runs out.

          - `BetaManagedAgentsRetryStatusExhausted object`

            This turn is dead and the session returns to idle. Client may send a new prompt. User messages that the agent has not yet read stay queued for a later turn. If the session has `async_tools` enabled, it can stay `running` with no time limit. The client can send a new prompt before it goes idle, which can end open tool calls. It can also go idle with `requires_action` if a tool call still waits on the client.

          - `BetaManagedAgentsRetryStatusTerminal object`

            The session encountered a terminal error and will transition to `terminated` state.

      - `BetaManagedAgentsRepositoryNotFoundErrorObject object`

        The repository host reported the repository as not found.

        - `type: "repository_not_found_error"`

        - `message: string`

          Human-readable error description.

        - `repository_url: string or null`

          URL of the repository that could not be cloned. Null when it could not be identified.

        - `retry_status: BetaManagedAgentsRetryStatusRetrying or BetaManagedAgentsRetryStatusExhausted or BetaManagedAgentsRetryStatusTerminal`

          What the client should do next. Always `retrying`: the session keeps running without the repository.

          - `BetaManagedAgentsRetryStatusRetrying object`

            The server is retrying automatically. Client should wait; the same error type may fire again as retrying, then once as exhausted when the retry budget runs out.

          - `BetaManagedAgentsRetryStatusExhausted object`

            This turn is dead and the session returns to idle. Client may send a new prompt. User messages that the agent has not yet read stay queued for a later turn. If the session has `async_tools` enabled, it can stay `running` with no time limit. The client can send a new prompt before it goes idle, which can end open tool calls. It can also go idle with `requires_action` if a tool call still waits on the client.

          - `BetaManagedAgentsRetryStatusTerminal object`

            The session encountered a terminal error and will transition to `terminated` state.

      - `BetaManagedAgentsRepositoryCheckoutErrorObject object`

        The requested branch or commit does not exist in the repository.

        - `type: "repository_checkout_error"`

        - `message: string`

          Human-readable error description.

        - `repository_url: string or null`

          URL of the repository that could not be cloned. Null when it could not be identified.

        - `retry_status: BetaManagedAgentsRetryStatusRetrying or BetaManagedAgentsRetryStatusExhausted or BetaManagedAgentsRetryStatusTerminal`

          What the client should do next. Always `retrying`: the session keeps running without the repository.

          - `BetaManagedAgentsRetryStatusRetrying object`

            The server is retrying automatically. Client should wait; the same error type may fire again as retrying, then once as exhausted when the retry budget runs out.

          - `BetaManagedAgentsRetryStatusExhausted object`

            This turn is dead and the session returns to idle. Client may send a new prompt. User messages that the agent has not yet read stay queued for a later turn. If the session has `async_tools` enabled, it can stay `running` with no time limit. The client can send a new prompt before it goes idle, which can end open tool calls. It can also go idle with `requires_action` if a tool call still waits on the client.

          - `BetaManagedAgentsRetryStatusTerminal object`

            The session encountered a terminal error and will transition to `terminated` state.

      - `BetaManagedAgentsRepositoryCloneErrorObject object`

        The repository could not be cloned.

        - `type: "repository_clone_error"`

        - `message: string`

          Human-readable error description.

        - `repository_url: string or null`

          URL of the repository that could not be cloned. Null when it could not be identified.

        - `retry_status: BetaManagedAgentsRetryStatusRetrying or BetaManagedAgentsRetryStatusExhausted or BetaManagedAgentsRetryStatusTerminal`

          What the client should do next. Always `retrying`: the session keeps running without the repository.

          - `BetaManagedAgentsRetryStatusRetrying object`

            The server is retrying automatically. Client should wait; the same error type may fire again as retrying, then once as exhausted when the retry budget runs out.

          - `BetaManagedAgentsRetryStatusExhausted object`

            This turn is dead and the session returns to idle. Client may send a new prompt. User messages that the agent has not yet read stay queued for a later turn. If the session has `async_tools` enabled, it can stay `running` with no time limit. The client can send a new prompt before it goes idle, which can end open tool calls. It can also go idle with `requires_action` if a tool call still waits on the client.

          - `BetaManagedAgentsRetryStatusTerminal object`

            The session encountered a terminal error and will transition to `terminated` state.

      - `BetaManagedAgentsMediaDownloadFailedErrorObject object`

        The agent went on without an image or document, because its URL could not be downloaded.

        - `type: "media_download_failed_error"`

        - `content_index: number or null`

          The block's zero-based position in that event's `content`. Null when the position is not known.

          format: int32

        - `event_id: string or null`

          The `id` of the event whose `content` holds the block. Null when the event is not known.

        - `message: string`

          Human-readable error description.

        - `retry_status: BetaManagedAgentsRetryStatusRetrying or BetaManagedAgentsRetryStatusExhausted or BetaManagedAgentsRetryStatusTerminal`

          What the client should do next. Always `retrying`: the session keeps running without the content block.

          - `BetaManagedAgentsRetryStatusRetrying object`

            The server is retrying automatically. Client should wait; the same error type may fire again as retrying, then once as exhausted when the retry budget runs out.

          - `BetaManagedAgentsRetryStatusExhausted object`

            This turn is dead and the session returns to idle. Client may send a new prompt. User messages that the agent has not yet read stay queued for a later turn. If the session has `async_tools` enabled, it can stay `running` with no time limit. The client can send a new prompt before it goes idle, which can end open tool calls. It can also go idle with `requires_action` if a tool call still waits on the client.

          - `BetaManagedAgentsRetryStatusTerminal object`

            The session encountered a terminal error and will transition to `terminated` state.

      - `BetaManagedAgentsMediaProcessingFailedErrorObject object`

        The agent went on without an image or document, because its content could not be read.

        - `type: "media_processing_failed_error"`

        - `content_index: number or null`

          The block's zero-based position in that event's `content`. Null when the position is not known.

          format: int32

        - `event_id: string or null`

          The `id` of the event whose `content` holds the block. Null when the event is not known.

        - `message: string`

          Human-readable error description.

        - `retry_status: BetaManagedAgentsRetryStatusRetrying or BetaManagedAgentsRetryStatusExhausted or BetaManagedAgentsRetryStatusTerminal`

          What the client should do next. Always `retrying`: the session keeps running without the content block.

          - `BetaManagedAgentsRetryStatusRetrying object`

            The server is retrying automatically. Client should wait; the same error type may fire again as retrying, then once as exhausted when the retry budget runs out.

          - `BetaManagedAgentsRetryStatusExhausted object`

            This turn is dead and the session returns to idle. Client may send a new prompt. User messages that the agent has not yet read stay queued for a later turn. If the session has `async_tools` enabled, it can stay `running` with no time limit. The client can send a new prompt before it goes idle, which can end open tool calls. It can also go idle with `requires_action` if a tool call still waits on the client.

          - `BetaManagedAgentsRetryStatusTerminal object`

            The session encountered a terminal error and will transition to `terminated` state.

      - `BetaManagedAgentsImageDimensionsTooLargeErrorObject object`

        The agent went on without an image, because its width or height is over the limit. The limit is lower on a model request with many images.

        - `type: "image_dimensions_too_large_error"`

        - `content_index: number or null`

          The block's zero-based position in that event's `content`. Null when the position is not known.

          format: int32

        - `event_id: string or null`

          The `id` of the event whose `content` holds the block. Null when the event is not known.

        - `message: string`

          Human-readable error description.

        - `retry_status: BetaManagedAgentsRetryStatusRetrying or BetaManagedAgentsRetryStatusExhausted or BetaManagedAgentsRetryStatusTerminal`

          What the client should do next. Always `retrying`: the session keeps running without the content block.

          - `BetaManagedAgentsRetryStatusRetrying object`

            The server is retrying automatically. Client should wait; the same error type may fire again as retrying, then once as exhausted when the retry budget runs out.

          - `BetaManagedAgentsRetryStatusExhausted object`

            This turn is dead and the session returns to idle. Client may send a new prompt. User messages that the agent has not yet read stay queued for a later turn. If the session has `async_tools` enabled, it can stay `running` with no time limit. The client can send a new prompt before it goes idle, which can end open tool calls. It can also go idle with `requires_action` if a tool call still waits on the client.

          - `BetaManagedAgentsRetryStatusTerminal object`

            The session encountered a terminal error and will transition to `terminated` state.

      - `BetaManagedAgentsFileNotFoundErrorObject object`

        The agent went on without an image or document, because its File no longer exists or the session cannot access it.

        - `type: "file_not_found_error"`

        - `content_index: number or null`

          The block's zero-based position in that event's `content`. Null when the position is not known.

          format: int32

        - `event_id: string or null`

          The `id` of the event whose `content` holds the block. Null when the event is not known.

        - `message: string`

          Human-readable error description.

        - `retry_status: BetaManagedAgentsRetryStatusRetrying or BetaManagedAgentsRetryStatusExhausted or BetaManagedAgentsRetryStatusTerminal`

          What the client should do next. Always `retrying`: the session keeps running without the content block.

          - `BetaManagedAgentsRetryStatusRetrying object`

            The server is retrying automatically. Client should wait; the same error type may fire again as retrying, then once as exhausted when the retry budget runs out.

          - `BetaManagedAgentsRetryStatusExhausted object`

            This turn is dead and the session returns to idle. Client may send a new prompt. User messages that the agent has not yet read stay queued for a later turn. If the session has `async_tools` enabled, it can stay `running` with no time limit. The client can send a new prompt before it goes idle, which can end open tool calls. It can also go idle with `requires_action` if a tool call still waits on the client.

          - `BetaManagedAgentsRetryStatusTerminal object`

            The session encountered a terminal error and will transition to `terminated` state.

      - `BetaManagedAgentsMediaRejectedErrorObject object`

        The agent went on without an image or document, because a model request was rejected for a cause that has no type of its own. The image or document may be fine.

        - `type: "media_rejected_error"`

        - `content_index: number or null`

          The block's zero-based position in that event's `content`. Null when the position is not known.

          format: int32

        - `event_id: string or null`

          The `id` of the event whose `content` holds the block. Null when the event is not known.

        - `message: string`

          Human-readable error description.

        - `retry_status: BetaManagedAgentsRetryStatusRetrying or BetaManagedAgentsRetryStatusExhausted or BetaManagedAgentsRetryStatusTerminal`

          What the client should do next. Always `retrying`: the session keeps running without the content block.

          - `BetaManagedAgentsRetryStatusRetrying object`

            The server is retrying automatically. Client should wait; the same error type may fire again as retrying, then once as exhausted when the retry budget runs out.

          - `BetaManagedAgentsRetryStatusExhausted object`

            This turn is dead and the session returns to idle. Client may send a new prompt. User messages that the agent has not yet read stay queued for a later turn. If the session has `async_tools` enabled, it can stay `running` with no time limit. The client can send a new prompt before it goes idle, which can end open tool calls. It can also go idle with `requires_action` if a tool call still waits on the client.

          - `BetaManagedAgentsRetryStatusTerminal object`

            The session encountered a terminal error and will transition to `terminated` state.

    - `processed_at: string`

      Timestamp when the error occurred.

      format: date-time

  - `BetaManagedAgentsSessionStatusRescheduledEvent object`

    Indicates the session is recovering from an error state and is rescheduled for execution.

    - `type: "session.status_rescheduled"`

    - `id: string`

      Unique identifier for this event.

    - `processed_at: string`

      Timestamp of status change.

      format: date-time

  - `BetaManagedAgentsSessionStatusRunningEvent object`

    Indicates the session is actively running and the agent is working.

    - `type: "session.status_running"`

    - `id: string`

      Unique identifier for this event.

    - `processed_at: string`

      Timestamp of status change.

      format: date-time

  - `BetaManagedAgentsSessionStatusIdleEvent object`

    Indicates the agent has paused and is awaiting user input.

    - `type: "session.status_idle"`

    - `id: string`

      Unique identifier for this event.

    - `processed_at: string`

      Timestamp of status change.

      format: date-time

    - `stop_details: BetaManagedAgentsSessionRefusalStopDetails or null`

      Structured information about why the session stopped. `null` when there is nothing more to report.

      - `type: "refusal"`

      - `category: "cyber" or "bio" or "frontier_llm" or 3 more or null`

        The policy category that triggered the refusal, or `null` when there is no named category. New values can be added over time.

        - `"cyber"`

        - `"bio"`

        - `"frontier_llm"`

        - `"reasoning_extraction"`

        - `"general_harms"`

        - `"cryptanalysis"`

      - `explanation: string or null`

        Human-readable explanation of the refusal, or `null` when none is available. The wording can change, so do not parse it.

    - `stop_reason: BetaManagedAgentsSessionEndTurn or BetaManagedAgentsSessionRequiresAction or BetaManagedAgentsSessionRetriesExhausted or 2 more`

      - `BetaManagedAgentsSessionEndTurn object`

        The agent completed its turn naturally and is ready for the next user message.

        - `type: "end_turn"`

      - `BetaManagedAgentsSessionRequiresAction object`

        The agent is idle waiting on one or more blocking user-input events (tool confirmation, custom tool result, etc.). Resolving all of them transitions the session back to running. If the session has `async_tools` enabled, it can also go back to running after some of them are resolved, after an accepted `user.message`, or with no input from the client.

        - `type: "requires_action"`

        - `event_ids: array of string`

          The ids of events the agent is blocked on. Resolving fewer than all re-emits `session.status_idle` with the remainder. If the session has `async_tools` enabled, it can go to `running` first, and the next idle event can list other ids. Several idle events can list the same id, so execute each call only once.

      - `BetaManagedAgentsSessionRetriesExhausted object`

        The turn ended because repeated errors exhausted the retry budget or an error escalated to `retry_status: 'exhausted'`.

        - `type: "retries_exhausted"`

      - `BetaManagedAgentsSessionBudgetReached object`

        The agent stopped because the session's tracked list cost reached its budget, or because its usage includes a model with no list price (which the budget cannot measure). Raise the budget to continue — or, if raising is rejected because a model has no list price, remove the budget.

        - `type: "budget_reached"`

      - `BetaManagedAgentsSessionRefusal object`

        The turn ended because the model's response was refused, for example by a safety classifier.

        - `type: "refusal"`

  - `BetaManagedAgentsSessionStatusTerminatedEvent object`

    Indicates the session has terminated, either due to an error or completion.

    - `type: "session.status_terminated"`

    - `id: string`

      Unique identifier for this event.

    - `processed_at: string`

      Timestamp of status change.

      format: date-time

  - `BetaManagedAgentsSessionThreadCreatedEvent object`

    Emitted when a child thread is created. Written to the parent thread's output stream so clients observing the session see child creation.

    - `type: "session.thread_created"`

    - `id: string`

      Unique identifier for this event.

    - `agent_name: string`

      Name of the callable agent the thread runs.

    - `processed_at: string`

      Timestamp when the thread was created.

      format: date-time

    - `session_thread_id: string`

      Public `sthr_` ID of the newly created thread.

    - `workflow_run_id: string or null`

      Identifier of the workflow run that created the thread, or `null` for any other thread.

  - `BetaManagedAgentsSpanOutcomeEvaluationStartEvent object`

    Emitted when an outcome evaluation cycle begins.

    - `type: "span.outcome_evaluation_start"`

    - `id: string`

      Unique identifier for this event.

    - `iteration: number`

      0-indexed revision cycle. 0 is the first evaluation; 1 is the re-evaluation after the first revision; etc.

      format: int32

    - `outcome_id: string`

      The `outc_` ID of the outcome being evaluated.

    - `processed_at: string`

      Timestamp when outcome evaluation started.

      format: date-time

  - `BetaManagedAgentsSpanOutcomeEvaluationEndEvent object`

    Emitted when an outcome evaluation cycle completes. Carries the verdict and aggregate token usage. A verdict of `needs_revision` means another evaluation cycle follows; `satisfied`, `max_iterations_reached`, `failed`, or `interrupted` are terminal — no further evaluation cycles follow.

    - `type: "span.outcome_evaluation_end"`

    - `id: string`

      Unique identifier for this event.

    - `explanation: string`

      Human-readable explanation of the verdict. For `needs_revision`, describes which criteria failed and why.

    - `iteration: number`

      0-indexed revision cycle, matching the corresponding `span.outcome_evaluation_start`.

      format: int32

    - `outcome_evaluation_start_id: string`

      The id of the corresponding `span.outcome_evaluation_start` event.

    - `outcome_id: string`

      The `outc_` ID of the outcome being evaluated.

    - `processed_at: string`

      Timestamp when outcome evaluation ended.

      format: date-time

    - `result: string`

      Evaluation verdict. 'satisfied': criteria met, session goes idle. 'needs_revision': criteria not met, another revision cycle follows. 'max_iterations_reached': evaluation budget exhausted with criteria still unmet — one final acknowledgment turn follows before the session goes idle, but no further evaluation runs. 'failed': grader determined the rubric does not apply to the deliverables. 'interrupted': user sent an interrupt while evaluation was in progress.

    - `usage: BetaManagedAgentsSpanModelUsage`

      Aggregate token usage for this evaluation cycle. Sums across all grader model requests within the cycle.

      - `cache_creation_input_tokens: number`

        Tokens used to create prompt cache in this request.

        format: int32

      - `cache_read_input_tokens: number`

        Tokens read from prompt cache in this request.

        format: int32

      - `input_tokens: number`

        Input tokens consumed by this request.

        format: int32

      - `output_tokens: number`

        Output tokens generated by this request.

        format: int32

      - `speed: optional "standard" or "fast" or null`

        Inference speed tier this request actually ran at. Mirrors `usage.speed` on /v1/messages. Only present when the fast-mode beta is active.

        - `"standard"`

        - `"fast"`

  - `BetaManagedAgentsSpanModelRequestStartEvent object`

    Emitted when a model request is initiated by the agent.

    - `type: "span.model_request_start"`

    - `id: string`

      Unique identifier for this event.

    - `processed_at: string`

      Timestamp when the model request started.

      format: date-time

  - `BetaManagedAgentsSpanModelRequestEndEvent object`

    Emitted when a model request completes.

    - `type: "span.model_request_end"`

    - `id: string`

      Unique identifier for this event.

    - `is_error: boolean or null`

      Whether the model request resulted in an error.

    - `model_request_start_id: string`

      The id of the corresponding `span.model_request_start` event.

    - `model_usage: BetaManagedAgentsSpanModelUsage`

      Token usage for this model request.

    - `processed_at: string`

      Timestamp when the model request completed.

      format: date-time

  - `BetaManagedAgentsSpanOutcomeEvaluationOngoingEvent object`

    Periodic heartbeat emitted while an outcome evaluation cycle is in progress. Distinguishes 'evaluation is actively running' from 'evaluation is stuck' between the corresponding `span.outcome_evaluation_start` and `span.outcome_evaluation_end` events.

    - `type: "span.outcome_evaluation_ongoing"`

    - `id: string`

      Unique identifier for this event.

    - `iteration: number`

      0-indexed revision cycle, matching the corresponding `span.outcome_evaluation_start`.

      format: int32

    - `outcome_id: string`

      The `outc_` ID of the outcome being evaluated.

    - `processed_at: string`

      Timestamp when this heartbeat was emitted.

      format: date-time

  - `BetaManagedAgentsUserDefineOutcomeEvent object`

    Echo of a `user.define_outcome` input event. Carries the server-generated `outcome_id` that subsequent `span.outcome_evaluation_*` events reference.

    - `type: "user.define_outcome"`

    - `id: string`

      Unique identifier for this event.

    - `description: string`

      What the agent should produce. Copied from the input event.

    - `max_iterations: number or null`

      Evaluate-then-revise cycles before giving up. Default 3, max 20.

      format: int32

    - `outcome_id: string`

      Server-generated `outc_` ID for this outcome. Referenced by `span.outcome_evaluation_*` events and the session's `outcome_evaluations` list.

    - `processed_at: string`

      Timestamp when the outcome was accepted.

      format: date-time

    - `rubric: BetaManagedAgentsFileRubric or BetaManagedAgentsTextRubric`

      How to grade the outcome. File rubrics are currently resolved to their text content; clients should handle both variants.

      - `BetaManagedAgentsFileRubric object`

        Rubric referenced by a file uploaded via the Files API.

        - `type: "file"`

        - `file_id: string`

          ID of the rubric file.

      - `BetaManagedAgentsTextRubric object`

        Rubric content provided inline as text.

        - `type: "text"`

        - `content: string`

          Rubric content. Plain text or markdown — the grader treats it as freeform text.

  - `BetaManagedAgentsSessionDeletedEvent object`

    Emitted when a session has been deleted. Terminates any active event stream — no further events will be emitted for this session.

    - `type: "session.deleted"`

    - `id: string`

      Unique identifier for this event.

    - `processed_at: string`

      Timestamp when the session was deleted.

      format: date-time

  - `BetaManagedAgentsSessionThreadStatusRunningEvent object`

    A session thread has begun executing. Emitted on the thread's own stream and cross-posted to the primary stream for child threads.

    - `type: "session.thread_status_running"`

    - `id: string`

      Unique identifier for this event.

    - `agent_name: string`

      Name of the agent the thread runs.

    - `processed_at: string`

      Timestamp of the status transition.

      format: date-time

    - `session_thread_id: string`

      Public sthr_ ID of the thread that started running.

  - `BetaManagedAgentsSessionThreadStatusIdleEvent object`

    A session thread has yielded and is awaiting input. Emitted on the thread's own stream and cross-posted to the primary stream for child threads.

    - `type: "session.thread_status_idle"`

    - `id: string`

      Unique identifier for this event.

    - `agent_name: string`

      Name of the agent the thread runs.

    - `processed_at: string`

      Timestamp of the status transition.

      format: date-time

    - `session_thread_id: string`

      Public sthr_ ID of the thread that went idle.

    - `stop_details: BetaManagedAgentsSessionRefusalStopDetails or null`

      Structured information about why the thread stopped. `null` when there is nothing more to report.

    - `stop_reason: BetaManagedAgentsSessionEndTurn or BetaManagedAgentsSessionRequiresAction or BetaManagedAgentsSessionRetriesExhausted or 2 more`

      - `BetaManagedAgentsSessionEndTurn object`

        The agent completed its turn naturally and is ready for the next user message.

      - `BetaManagedAgentsSessionRequiresAction object`

        The agent is idle waiting on one or more blocking user-input events (tool confirmation, custom tool result, etc.). Resolving all of them transitions the session back to running. If the session has `async_tools` enabled, it can also go back to running after some of them are resolved, after an accepted `user.message`, or with no input from the client.

      - `BetaManagedAgentsSessionRetriesExhausted object`

        The turn ended because repeated errors exhausted the retry budget or an error escalated to `retry_status: 'exhausted'`.

      - `BetaManagedAgentsSessionBudgetReached object`

        The agent stopped because the session's tracked list cost reached its budget, or because its usage includes a model with no list price (which the budget cannot measure). Raise the budget to continue — or, if raising is rejected because a model has no list price, remove the budget.

      - `BetaManagedAgentsSessionRefusal object`

        The turn ended because the model's response was refused, for example by a safety classifier.

  - `BetaManagedAgentsSessionThreadStatusTerminatedEvent object`

    A session thread has terminated and will accept no further input. Emitted on the thread's own stream and cross-posted to the primary stream for child threads.

    - `type: "session.thread_status_terminated"`

    - `id: string`

      Unique identifier for this event.

    - `agent_name: string`

      Name of the agent the thread runs.

    - `processed_at: string`

      Timestamp of the status transition.

      format: date-time

    - `session_thread_id: string`

      Public sthr_ ID of the thread that terminated.

  - `BetaManagedAgentsUserToolResultEvent object`

    Event sent by the client providing the result of an agent-toolset tool execution. Only valid on `self_hosted` environments, where sandbox-routed tools are executed by the client rather than the server.

    - `type: "user.tool_result"`

    - `id: string`

      Unique identifier for this event.

    - `tool_use_id: string`

      The id of the `agent.tool_use` event this result corresponds to, which can be found in the last `session.status_idle` [event's](https://platform.claude.com/docs/en/api/beta/sessions/events/list?sdk=http#beta_managed_agents_session_requires_action.event_ids) `stop_reason.event_ids` field. If the session has `async_tools` enabled, the session may never enter the idle state, so watch for `agent.tool_use` events and not session status. Run a call only if its `evaluated_permission` is `allow`, or after a `user.tool_confirmation` allows it.

    - `content: optional array of BetaManagedAgentsTextBlock or BetaManagedAgentsImageBlock or BetaManagedAgentsDocumentBlock or BetaManagedAgentsSearchResultBlock`

      The result content returned by the tool.

      - `BetaManagedAgentsTextBlock object`

        Regular text content.

      - `BetaManagedAgentsImageBlock object`

        Image content specified directly as base64 data or as a reference via a URL.

      - `BetaManagedAgentsDocumentBlock object`

        Document content, either specified directly as base64 data, as text, or as a reference via a URL.

      - `BetaManagedAgentsSearchResultBlock object`

        A block containing a web search result.

    - `is_error: optional boolean or null`

      Whether the tool execution resulted in an error.

    - `processed_at: optional string or null`

      Timestamp when this result was processed.

      format: date-time

    - `session_thread_id: optional string or null`

      Set by the server to the subagent thread this result was routed to. Omitted when it was routed to the primary thread.

  - `BetaManagedAgentsSessionThreadStatusRescheduledEvent object`

    A session thread hit a transient error and is retrying automatically. Emitted on the thread's own stream and cross-posted to the primary stream for child threads.

    - `type: "session.thread_status_rescheduled"`

    - `id: string`

      Unique identifier for this event.

    - `agent_name: string`

      Name of the agent the thread runs.

    - `processed_at: string`

      Timestamp of the status transition.

      format: date-time

    - `session_thread_id: string`

      Public sthr_ ID of the thread that is retrying.

  - `BetaManagedAgentsSessionUpdatedEvent object`

    Emitted when an UpdateSession request changed at least one field. Carries only the fields that changed; absent fields were not part of the update. The new configuration applies from the next turn.

    - `type: "session.updated"`

    - `id: string`

      Unique identifier for this event.

    - `processed_at: string`

      Timestamp when the update was applied.

      format: date-time

    - `agent: optional BetaManagedAgentsSessionAgent or null`

      The session's effective agent configuration after the update. Present only when the update changed `agent` (tools or mcp_servers); when present it is the full materialised snapshot, not a diff.

      - `type: "agent"`

      - `id: string`

      - `description: string or null`

      - `execution_identity: BetaManagedAgentsExecutionIdentity`

        Execution principal snapshotted from the agent at session creation. Always present; `{"type": "service_account"}` when runs carry no customer-named principal.

        - `BetaManagedAgentsAWSRoleExecutionIdentity object`

          An AWS IAM role principal as returned in API responses.

          - `type: "aws_role"`

          - `role_arn: string`

            The IAM role's ARN.

        - `BetaManagedAgentsServiceAccountExecutionIdentity object`

          The Anthropic-managed service account as returned in API responses.

          - `type: "service_account"`

      - `mcp_servers: array of BetaManagedAgentsMCPServerURLDefinition`

        - `type: "url"`

        - `name: string`

        - `url: string`

      - `model: BetaManagedAgentsModelConfig`

        Model identifier and configuration.

        - `id: BetaManagedAgentsModel`

          The model that will power your agent.

          See [models](https://docs.anthropic.com/en/docs/models-overview) for additional details and options.

          - `"claude-opus-5-6"`

            Powerful intelligence for coding, knowledge work, and long-running agents

          - `"claude-sonnet-5-6"`

            Efficient model for coding and agents

          - `"claude-fable-5-2"`

            Built for the most ambitious work in coding, enterprise workflows, and the sciences

          - `"claude-haiku-5-5"`

            Fastest model for high-volume, real-time tasks

          - `"claude-sonnet-5-5"`

            Efficient model for coding and agents

          - `"claude-opus-5-5"`

            Powerful intelligence for coding, knowledge work, and long-running agents

          - `"claude-fable-5-1"`

            Frontier intelligence for ambitious tasks across coding, scientific discovery, and enterprise workflows

          - `"claude-sonnet-5"`

            Efficient model for coding and agents

          - `"claude-fable-5"`

            Next generation of intelligence for the hardest knowledge work and coding problems

          - `"claude-opus-5"`

            Powerful intelligence for long-running agents and coding

          - `"claude-opus-4-8"`

            Powerful intelligence for long-running agents and coding

          - `"claude-opus-4-7"`

            Powerful intelligence for long-running agents and coding

          - `"claude-opus-4-6"`

            Powerful intelligence for long-running agents and coding

          - `"claude-sonnet-4-6"`

            Best combination of speed and intelligence

          - `"claude-haiku-4-5"`

          - `"claude-haiku-4-5-20251001"`

          - `"claude-opus-4-5"`

            **Deprecated**: Will reach end-of-life on January 22, 2027. Please migrate to claude-opus-5-5. Visit https://docs.anthropic.com/en/docs/resources/model-deprecations for more information.

            Powerful intelligence for long-running agents and coding

          - `"claude-opus-4-5-20251101"`

            **Deprecated**: Will reach end-of-life on January 22, 2027. Please migrate to claude-opus-5-5. Visit https://docs.anthropic.com/en/docs/resources/model-deprecations for more information.

            Powerful intelligence for long-running agents and coding

          - `string`

        - `effort: optional BetaManagedAgentsEffortLow or BetaManagedAgentsEffortMedium or BetaManagedAgentsEffortHigh or 2 more`

          How hard Claude works on each inference call. One of `low`, `medium`, `high`, `xhigh`, `max`. Always present; resolved to the per-model default at save time when not supplied.

          - `BetaManagedAgentsEffortLow object`

            Low effort. Favors latency over reasoning depth.

            - `type: "low"`

          - `BetaManagedAgentsEffortMedium object`

            Medium effort. Balances latency and reasoning depth.

            - `type: "medium"`

          - `BetaManagedAgentsEffortHigh object`

            High effort. Favors reasoning depth.

            - `type: "high"`

          - `BetaManagedAgentsEffortXHigh object`

            Extra-high effort. Not all models accept this level.

            - `type: "xhigh"`

          - `BetaManagedAgentsEffortMax object`

            Maximum effort. Favors reasoning depth over latency.

            - `type: "max"`

        - `inference_geo: optional string`

          Geographic region for model inference. When unset, requests fall through to the workspace's default_inference_geo.

        - `speed: optional "standard" or "fast"`

          Inference speed mode. `fast` provides significantly faster output token generation at premium pricing. Defaults to `standard`. Not all models support `fast`; invalid combinations are rejected at create time.

          - `"standard"`

          - `"fast"`

      - `multiagent: BetaManagedAgentsSessionMultiagent or null`

        Resolved multiagent orchestration configuration. Null when the agent is single-threaded.

        - `BetaManagedAgentsSessionMultiagentCoordinator object`

          Resolved coordinator topology with full agent definitions for each roster member.

          - `type: "coordinator"`

          - `agents: array of BetaManagedAgentsSessionThreadAgent or BetaManagedAgentsAdvisor`

            Full `agent` definitions the coordinator may spawn as session threads.

            - `BetaManagedAgentsSessionThreadAgent object`

              Resolved `agent` definition for a single `session_thread`. Snapshot of the agent at thread creation time. The multiagent roster is not repeated here; read it from `Session.agent`.

              - `type: "agent"`

              - `id: string`

              - `description: string or null`

              - `execution_identity: BetaManagedAgentsExecutionIdentity`

                Execution principal snapshotted from the agent at session creation. Always present; `{"type": "service_account"}` when runs carry no customer-named principal.

              - `mcp_servers: array of BetaManagedAgentsMCPServerURLDefinition`

                - `type: "url"`

                - `name: string`

                - `url: string`

              - `model: BetaManagedAgentsModelConfig`

                Model identifier and configuration.

              - `name: string`

              - `skills: array of BetaManagedAgentsAnthropicSkill or BetaManagedAgentsCustomSkill`

                - `BetaManagedAgentsAnthropicSkill object`

                  A resolved Anthropic-managed skill.

                  - `type: "anthropic"`

                  - `skill_id: string`

                  - `version: string`

                - `BetaManagedAgentsCustomSkill object`

                  A resolved user-created custom skill.

                  - `type: "custom"`

                  - `skill_id: string`

                  - `version: string`

              - `system: string or null`

              - `tools: array of BetaManagedAgentsAgentToolset20260401 or BetaManagedAgentsMCPToolset or BetaManagedAgentsCustomTool`

                - `BetaManagedAgentsAgentToolset20260401 object`

                  - `type: "agent_toolset_20260401"`

                  - `configs: array of BetaManagedAgentsAgentToolConfig`

                    - `BetaManagedAgentsBashToolConfig object`

                      Configuration for the bash tool.

                      - `type: "bash"`

                      - `enabled: boolean`

                      - `name: "bash"`

                      - `permission_policy: BetaManagedAgentsAlwaysAllowPolicy or BetaManagedAgentsAlwaysAskPolicy or BetaManagedAgentsAutoPolicy`

                        Permission policy for tool execution.

                        - `BetaManagedAgentsAlwaysAllowPolicy object`

                          Tool calls are automatically approved without user confirmation.

                          - `type: "always_allow"`

                        - `BetaManagedAgentsAlwaysAskPolicy object`

                          Tool calls require user confirmation before execution.

                          - `type: "always_ask"`

                        - `BetaManagedAgentsAutoPolicy object`

                          The server decides each tool call individually: it judges, from the tool, its input, and the session content so far, whether the call is safe to execute or high-risk, and evaluates it to allow when judged safe and to deny when judged high-risk. A call the server cannot reach a judgement on evaluates to ask, or for some causes to deny, for example when the organization is out of credits or has reached a spend limit.

                          - `type: "auto"`

                    - `BetaManagedAgentsEditToolConfig object`

                      Configuration for the edit tool.

                      - `type: "edit"`

                      - `enabled: boolean`

                      - `name: "edit"`

                      - `permission_policy: BetaManagedAgentsAlwaysAllowPolicy or BetaManagedAgentsAlwaysAskPolicy or BetaManagedAgentsAutoPolicy`

                        Permission policy for tool execution.

                        - `BetaManagedAgentsAlwaysAllowPolicy object`

                          Tool calls are automatically approved without user confirmation.

                        - `BetaManagedAgentsAlwaysAskPolicy object`

                          Tool calls require user confirmation before execution.

                        - `BetaManagedAgentsAutoPolicy object`

                          The server decides each tool call individually: it judges, from the tool, its input, and the session content so far, whether the call is safe to execute or high-risk, and evaluates it to allow when judged safe and to deny when judged high-risk. A call the server cannot reach a judgement on evaluates to ask, or for some causes to deny, for example when the organization is out of credits or has reached a spend limit.

                    - `BetaManagedAgentsReadToolConfig object`

                      Configuration for the read tool.

                      - `type: "read"`

                      - `enabled: boolean`

                      - `name: "read"`

                      - `permission_policy: BetaManagedAgentsAlwaysAllowPolicy or BetaManagedAgentsAlwaysAskPolicy or BetaManagedAgentsAutoPolicy`

                        Permission policy for tool execution.

                        - `BetaManagedAgentsAlwaysAllowPolicy object`

                          Tool calls are automatically approved without user confirmation.

                        - `BetaManagedAgentsAlwaysAskPolicy object`

                          Tool calls require user confirmation before execution.

                        - `BetaManagedAgentsAutoPolicy object`

                          The server decides each tool call individually: it judges, from the tool, its input, and the session content so far, whether the call is safe to execute or high-risk, and evaluates it to allow when judged safe and to deny when judged high-risk. A call the server cannot reach a judgement on evaluates to ask, or for some causes to deny, for example when the organization is out of credits or has reached a spend limit.

                    - `BetaManagedAgentsWriteToolConfig object`

                      Configuration for the write tool.

                      - `type: "write"`

                      - `enabled: boolean`

                      - `name: "write"`

                      - `permission_policy: BetaManagedAgentsAlwaysAllowPolicy or BetaManagedAgentsAlwaysAskPolicy or BetaManagedAgentsAutoPolicy`

                        Permission policy for tool execution.

                        - `BetaManagedAgentsAlwaysAllowPolicy object`

                          Tool calls are automatically approved without user confirmation.

                        - `BetaManagedAgentsAlwaysAskPolicy object`

                          Tool calls require user confirmation before execution.

                        - `BetaManagedAgentsAutoPolicy object`

                          The server decides each tool call individually: it judges, from the tool, its input, and the session content so far, whether the call is safe to execute or high-risk, and evaluates it to allow when judged safe and to deny when judged high-risk. A call the server cannot reach a judgement on evaluates to ask, or for some causes to deny, for example when the organization is out of credits or has reached a spend limit.

                    - `BetaManagedAgentsGlobToolConfig object`

                      Configuration for the glob tool.

                      - `type: "glob"`

                      - `enabled: boolean`

                      - `name: "glob"`

                      - `permission_policy: BetaManagedAgentsAlwaysAllowPolicy or BetaManagedAgentsAlwaysAskPolicy or BetaManagedAgentsAutoPolicy`

                        Permission policy for tool execution.

                        - `BetaManagedAgentsAlwaysAllowPolicy object`

                          Tool calls are automatically approved without user confirmation.

                        - `BetaManagedAgentsAlwaysAskPolicy object`

                          Tool calls require user confirmation before execution.

                        - `BetaManagedAgentsAutoPolicy object`

                          The server decides each tool call individually: it judges, from the tool, its input, and the session content so far, whether the call is safe to execute or high-risk, and evaluates it to allow when judged safe and to deny when judged high-risk. A call the server cannot reach a judgement on evaluates to ask, or for some causes to deny, for example when the organization is out of credits or has reached a spend limit.

                    - `BetaManagedAgentsGrepToolConfig object`

                      Configuration for the grep tool.

                      - `type: "grep"`

                      - `enabled: boolean`

                      - `name: "grep"`

                      - `permission_policy: BetaManagedAgentsAlwaysAllowPolicy or BetaManagedAgentsAlwaysAskPolicy or BetaManagedAgentsAutoPolicy`

                        Permission policy for tool execution.

                        - `BetaManagedAgentsAlwaysAllowPolicy object`

                          Tool calls are automatically approved without user confirmation.

                        - `BetaManagedAgentsAlwaysAskPolicy object`

                          Tool calls require user confirmation before execution.

                        - `BetaManagedAgentsAutoPolicy object`

                          The server decides each tool call individually: it judges, from the tool, its input, and the session content so far, whether the call is safe to execute or high-risk, and evaluates it to allow when judged safe and to deny when judged high-risk. A call the server cannot reach a judgement on evaluates to ask, or for some causes to deny, for example when the organization is out of credits or has reached a spend limit.

                    - `BetaManagedAgentsWebFetchToolConfig object`

                      Configuration for the web_fetch tool.

                      - `type: "web_fetch"`

                      - `enabled: boolean`

                      - `name: "web_fetch"`

                      - `permission_policy: BetaManagedAgentsAlwaysAllowPolicy or BetaManagedAgentsAlwaysAskPolicy or BetaManagedAgentsAutoPolicy`

                        Permission policy for tool execution.

                        - `BetaManagedAgentsAlwaysAllowPolicy object`

                          Tool calls are automatically approved without user confirmation.

                        - `BetaManagedAgentsAlwaysAskPolicy object`

                          Tool calls require user confirmation before execution.

                        - `BetaManagedAgentsAutoPolicy object`

                          The server decides each tool call individually: it judges, from the tool, its input, and the session content so far, whether the call is safe to execute or high-risk, and evaluates it to allow when judged safe and to deny when judged high-risk. A call the server cannot reach a judgement on evaluates to ask, or for some causes to deny, for example when the organization is out of credits or has reached a spend limit.

                      - `url_sources: BetaManagedAgentsWebFetchURLSources or null`

                        Which sources contribute URLs the tool may fetch, always in the object form. Null when not set, which allows every source.

                        - `client_tool_results: BetaManagedAgentsWebFetchURLSourceToolFilter or null`

                          Which custom tools' results contribute URLs that may be fetched. Null when not set, which allows every custom tool's results.

                          - `BetaManagedAgentsWebFetchURLSourceAll object`

                            Every URL from this source may be fetched. This is the default.

                            - `type: "all"`

                          - `BetaManagedAgentsWebFetchURLSourceNone object`

                            This source contributes no URLs that may be fetched.

                            - `type: "none"`

                          - `BetaManagedAgentsWebFetchURLSourceOnly object`

                            Only the named tools' results contribute URLs that may be fetched.

                            - `type: "only"`

                            - `tools: array of BetaManagedAgentsWebFetchURLSourceToolReference`

                              The tools whose results contribute. Between 1 and 128 entries, each with a different name. An empty list is rejected; use "none" to allow no tool's results.

                              - `type: "tool_reference"`

                                Must be "tool_reference".

                              - `name: string`

                                Name of the tool. Compared exactly, so upper and lower case letters are different.

                                minLength: 1, maxLength: 128

                          - `BetaManagedAgentsWebFetchURLSourceExcept object`

                            Every tool's results contribute URLs that may be fetched, except the named tools' results.

                            - `type: "except"`

                            - `tools: array of BetaManagedAgentsWebFetchURLSourceToolReference`

                              The tools whose results do not contribute. Between 1 and 128 entries, each with a different name. An empty list is rejected; use "all" to leave out no tool's results.

                              - `type: "tool_reference"`

                                Must be "tool_reference".

                              - `name: string`

                                Name of the tool. Compared exactly, so upper and lower case letters are different.

                                minLength: 1, maxLength: 128

                        - `server_tool_results: BetaManagedAgentsWebFetchURLSourceToolFilter or null`

                          Which of the web_search and web_fetch tools' results contribute URLs that may be fetched. Null when not set, which allows both.

                        - `user_input: BetaManagedAgentsWebFetchURLSourceUserInput or null`

                          Whether URLs in the text of user messages may be fetched. Null when not set, which allows them.

                          - `BetaManagedAgentsWebFetchURLSourceAll object`

                            Every URL from this source may be fetched. This is the default.

                          - `BetaManagedAgentsWebFetchURLSourceNone object`

                            This source contributes no URLs that may be fetched.

                      - `allowed_domains: optional array of string`

                      - `blocked_domains: optional array of string`

                      - `max_content_tokens: optional number or null`

                        format: int32

                    - `BetaManagedAgentsWebSearchToolConfig object`

                      Configuration for the web_search tool.

                      - `type: "web_search"`

                      - `enabled: boolean`

                      - `name: "web_search"`

                      - `permission_policy: BetaManagedAgentsAlwaysAllowPolicy or BetaManagedAgentsAlwaysAskPolicy or BetaManagedAgentsAutoPolicy`

                        Permission policy for tool execution.

                        - `BetaManagedAgentsAlwaysAllowPolicy object`

                          Tool calls are automatically approved without user confirmation.

                        - `BetaManagedAgentsAlwaysAskPolicy object`

                          Tool calls require user confirmation before execution.

                        - `BetaManagedAgentsAutoPolicy object`

                          The server decides each tool call individually: it judges, from the tool, its input, and the session content so far, whether the call is safe to execute or high-risk, and evaluates it to allow when judged safe and to deny when judged high-risk. A call the server cannot reach a judgement on evaluates to ask, or for some causes to deny, for example when the organization is out of credits or has reached a spend limit.

                      - `allowed_domains: optional array of string`

                      - `blocked_domains: optional array of string`

                      - `user_location: optional BetaManagedAgentsUserLocation or null`

                        Approximate user location for search result localization.

                        - `type: "approximate"`

                          Location precision. Only "approximate" is supported.

                        - `city: optional string or null`

                          City name.

                          minLength: 1, maxLength: 255

                        - `country: optional string or null`

                          Two-letter ISO 3166-1 country code, uppercase.

                          pattern: ^[A-Z]{2}$

                        - `region: optional string or null`

                          Region or state name.

                          minLength: 1, maxLength: 255

                        - `timezone: optional string or null`

                          IANA timezone identifier, e.g. "America/Los_Angeles".

                          minLength: 1, maxLength: 255

                  - `default_config: BetaManagedAgentsAgentToolsetDefaultConfig`

                    Resolved default configuration for agent tools.

                    - `enabled: boolean`

                    - `permission_policy: BetaManagedAgentsAlwaysAllowPolicy or BetaManagedAgentsAlwaysAskPolicy or BetaManagedAgentsAutoPolicy`

                      Permission policy for tool execution.

                      - `BetaManagedAgentsAlwaysAllowPolicy object`

                        Tool calls are automatically approved without user confirmation.

                      - `BetaManagedAgentsAlwaysAskPolicy object`

                        Tool calls require user confirmation before execution.

                      - `BetaManagedAgentsAutoPolicy object`

                        The server decides each tool call individually: it judges, from the tool, its input, and the session content so far, whether the call is safe to execute or high-risk, and evaluates it to allow when judged safe and to deny when judged high-risk. A call the server cannot reach a judgement on evaluates to ask, or for some causes to deny, for example when the organization is out of credits or has reached a spend limit.

                - `BetaManagedAgentsMCPToolset object`

                  - `type: "mcp_toolset"`

                  - `configs: array of BetaManagedAgentsMCPToolConfig`

                    - `enabled: boolean`

                    - `name: string`

                    - `permission_policy: BetaManagedAgentsAlwaysAllowPolicy or BetaManagedAgentsAlwaysAskPolicy or BetaManagedAgentsAutoPolicy`

                      Permission policy for tool execution.

                      - `BetaManagedAgentsAlwaysAllowPolicy object`

                        Tool calls are automatically approved without user confirmation.

                      - `BetaManagedAgentsAlwaysAskPolicy object`

                        Tool calls require user confirmation before execution.

                      - `BetaManagedAgentsAutoPolicy object`

                        The server decides each tool call individually: it judges, from the tool, its input, and the session content so far, whether the call is safe to execute or high-risk, and evaluates it to allow when judged safe and to deny when judged high-risk. A call the server cannot reach a judgement on evaluates to ask, or for some causes to deny, for example when the organization is out of credits or has reached a spend limit.

                  - `default_config: BetaManagedAgentsMCPToolsetDefaultConfig`

                    Resolved default configuration for all tools from an MCP server.

                    - `enabled: boolean`

                    - `permission_policy: BetaManagedAgentsAlwaysAllowPolicy or BetaManagedAgentsAlwaysAskPolicy or BetaManagedAgentsAutoPolicy`

                      Permission policy for tool execution.

                      - `BetaManagedAgentsAlwaysAllowPolicy object`

                        Tool calls are automatically approved without user confirmation.

                      - `BetaManagedAgentsAlwaysAskPolicy object`

                        Tool calls require user confirmation before execution.

                      - `BetaManagedAgentsAutoPolicy object`

                        The server decides each tool call individually: it judges, from the tool, its input, and the session content so far, whether the call is safe to execute or high-risk, and evaluates it to allow when judged safe and to deny when judged high-risk. A call the server cannot reach a judgement on evaluates to ask, or for some causes to deny, for example when the organization is out of credits or has reached a spend limit.

                  - `mcp_server_name: string`

                - `BetaManagedAgentsCustomTool object`

                  A custom tool as returned in API responses.

                  - `type: "custom"`

                  - `description: string`

                  - `input_schema: BetaManagedAgentsCustomToolInputSchema`

                    JSON Schema for custom tool input parameters.

                    - `type: "object"`

                    - `properties: optional map[unknown] or null`

                    - `required: optional array of string or null`

                  - `name: string`

                  - `permission_policy: optional BetaManagedAgentsAlwaysAllowPolicy or BetaManagedAgentsAlwaysAskPolicy or BetaManagedAgentsAutoPolicy`

                    Permission policy for this tool. Can be absent when none was set, which means always_allow.

                    - `BetaManagedAgentsAlwaysAllowPolicy object`

                      Tool calls are automatically approved without user confirmation.

                    - `BetaManagedAgentsAlwaysAskPolicy object`

                      Tool calls require user confirmation before execution.

                    - `BetaManagedAgentsAutoPolicy object`

                      The server decides each tool call individually: it judges, from the tool, its input, and the session content so far, whether the call is safe to execute or high-risk, and evaluates it to allow when judged safe and to deny when judged high-risk. A call the server cannot reach a judgement on evaluates to ask, or for some causes to deny, for example when the organization is out of credits or has reached a spend limit.

              - `version: number`

                format: int32

            - `BetaManagedAgentsAdvisor object`

              Platform advisor roster entry: a model the session's primary thread may consult mid-turn.

              - `type: "advisor"`

              - `model: string`

                The advisor model id.

        - `BetaManagedAgentsSessionMultiagent20261001 object`

          Resolved multiagent configuration with three members, as copied to the `session` at creation.

          - `type: "multiagent_20261001"`

          - `advisor: BetaManagedAgentsMultiagentAdvisor`

            Whether the session's primary thread can consult an advisor model.

            - `BetaManagedAgentsMultiagentAdvisorEnabled object`

              The session's primary thread can consult `model` mid-turn.

              - `type: "enabled"`

              - `model: string`

                The advisor model id.

            - `BetaManagedAgentsMultiagentAdvisorDisabled object`

              The agent has no advisor.

              - `type: "disabled"`

          - `subagents: BetaManagedAgentsSessionMultiagentSubagents`

            Whether the agent can spawn session threads.

            - `BetaManagedAgentsSessionMultiagentSubagentsEnabled object`

              The agent can spawn session threads.

              - `type: "enabled"`

              - `inline_agents: BetaManagedAgentsMultiagentInlineAgents`

                Whether the agent can define inline agents, which are not saved, when it spawns session threads.

                - `BetaManagedAgentsMultiagentInlineAgentsEnabled object`

                  The agent can define inline agents.

                  - `type: "enabled"`

                - `BetaManagedAgentsMultiagentInlineAgentsDisabled object`

                  The agent cannot define inline agents.

                  - `type: "disabled"`

              - `predefined_agents: array of BetaManagedAgentsSessionThreadAgent`

                Full `agent` definitions of the predefined agents, which are saved agents that this agent can spawn as session threads.

                - `type: "agent"`

                - `id: string`

                - `description: string or null`

                - `execution_identity: BetaManagedAgentsExecutionIdentity`

                  Execution principal snapshotted from the agent at session creation. Always present; `{"type": "service_account"}` when runs carry no customer-named principal.

                - `mcp_servers: array of BetaManagedAgentsMCPServerURLDefinition`

                - `model: BetaManagedAgentsModelConfig`

                  Model identifier and configuration.

                - `name: string`

                - `skills: array of BetaManagedAgentsAnthropicSkill or BetaManagedAgentsCustomSkill`

                - `system: string or null`

                - `tools: array of BetaManagedAgentsAgentToolset20260401 or BetaManagedAgentsMCPToolset or BetaManagedAgentsCustomTool`

                - `version: number`

                  format: int32

            - `BetaManagedAgentsMultiagentSubagentsDisabled object`

              The agent cannot spawn session threads.

              - `type: "disabled"`

          - `workflows: BetaManagedAgentsSessionMultiagentWorkflows`

            Whether the agent can start workflow runs.

            - `BetaManagedAgentsSessionMultiagentWorkflowsEnabled object`

              The agent can start workflow runs.

              - `type: "enabled"`

              - `inline_agents: BetaManagedAgentsMultiagentInlineAgents`

                Whether a run's plan can define inline agents, which are not saved.

              - `predefined_agents: array of BetaManagedAgentsSessionThreadAgent`

                Full `agent` definitions of the predefined agents, which are saved agents that a run's plan can use.

                - `type: "agent"`

                - `id: string`

                - `description: string or null`

                - `execution_identity: BetaManagedAgentsExecutionIdentity`

                  Execution principal snapshotted from the agent at session creation. Always present; `{"type": "service_account"}` when runs carry no customer-named principal.

                - `mcp_servers: array of BetaManagedAgentsMCPServerURLDefinition`

                - `model: BetaManagedAgentsModelConfig`

                  Model identifier and configuration.

                - `name: string`

                - `skills: array of BetaManagedAgentsAnthropicSkill or BetaManagedAgentsCustomSkill`

                - `system: string or null`

                - `tools: array of BetaManagedAgentsAgentToolset20260401 or BetaManagedAgentsMCPToolset or BetaManagedAgentsCustomTool`

                - `version: number`

                  format: int32

            - `BetaManagedAgentsMultiagentWorkflowsDisabled object`

              The agent cannot start workflow runs.

              - `type: "disabled"`

      - `name: string`

      - `skills: array of BetaManagedAgentsAnthropicSkill or BetaManagedAgentsCustomSkill`

        - `BetaManagedAgentsAnthropicSkill object`

          A resolved Anthropic-managed skill.

        - `BetaManagedAgentsCustomSkill object`

          A resolved user-created custom skill.

      - `system: string or null`

      - `tools: array of BetaManagedAgentsAgentToolset20260401 or BetaManagedAgentsMCPToolset or BetaManagedAgentsCustomTool`

        - `BetaManagedAgentsAgentToolset20260401 object`

        - `BetaManagedAgentsMCPToolset object`

        - `BetaManagedAgentsCustomTool object`

          A custom tool as returned in API responses.

      - `version: number`

        format: int32

    - `budget: optional BetaManagedAgentsBudgetLimit or null`

      The session's budget after the update: the new budget when set or replaced, or null when the update removed it. Present only when the update changed the budget.

      - `type: "limit"`

      - `max_list_cost: BetaMonetaryAmount`

        Maximum list cost the session may accrue. List price is used regardless of any negotiated discount, so the cap fires at or before the actual charge.

        - `amount: string`

          Amount in minor units of the currency, as an integer decimal string with no leading zeros: "2500" is $25.00 and "50" is fifty cents. A string rather than a number so no float rounding is ever applied.

          maxLength: 19, pattern: ^(0|[1-9]\d*)$

        - `currency: BetaCurrency`

          Uppercase ISO-4217 currency code. `USD` is the only currency currently supported; the accepted set is closed and grows only when a new currency is priced.

    - `metadata: optional map[string]`

      The session's full metadata bag after the update. Present when the update set non-empty metadata; absent when metadata was unchanged or cleared to empty.

    - `title: optional string or null`

      The session's new title. Present only when the update changed it.

  - `BetaManagedAgentsSystemMessageEvent object`

    A mid-conversation system message event. Carries system-role content that is appended to the session as a `role: "system"` turn.

    - `type: "system.message"`

    - `id: string`

      Unique identifier for this event.

    - `content: array of BetaManagedAgentsSystemContentBlock`

      System content blocks. Text-only.

      - `type: "text"`

      - `text: string`

        The text content.

        minLength: 1

    - `processed_at: optional string or null`

      Timestamp when this system message was processed.

      format: date-time

  - `BetaManagedAgentsSessionUsageEvent object`

    Periodic snapshot of the session's cumulative usage and tracked list cost.

    - `type: "session.usage"`

    - `id: string`

      Unique identifier for this event.

    - `processed_at: string`

      Timestamp when the snapshot was taken.

      format: date-time

    - `usage: BetaManagedAgentsSessionUsageSnapshot`

      The session's cumulative usage at the snapshot time.

      - `active_seconds: optional number`

        Cumulative time in seconds during which the session had at least one thread in running status. Overlapping activity from concurrent threads is counted once. This is the duration the session's runtime cost is priced on.

        format: double

      - `cache_creation: optional BetaManagedAgentsCacheCreationUsage`

        Tokens used to create prompt cache entries, broken down by cache TTL.

        - `ephemeral_1h_input_tokens: optional number`

          Tokens used to create 1-hour ephemeral cache entries.

          format: int64

        - `ephemeral_5m_input_tokens: optional number`

          Tokens used to create 5-minute ephemeral cache entries.

          format: int64

      - `cache_read_input_tokens: optional number`

        Total tokens read from prompt cache.

        format: int64

      - `input_tokens: optional number`

        Total input tokens consumed across all turns.

        format: int64

      - `list_cost: optional BetaMonetaryAmount`

        Cumulative list cost of the session across all turns, priced at public list rates.

      - `output_tokens: optional number`

        Total output tokens generated across all turns.

        format: int64

      - `server_tool_use: optional BetaManagedAgentsServerToolUsage`

        Cumulative server-executed tool usage across all turns.

        - `web_fetch_requests: optional number`

          Number of server-executed web fetch requests.

          format: int32

        - `web_search_requests: optional number`

          Number of server-executed web search requests.

          format: int32

    - `budget: optional BetaManagedAgentsBudgetLimit or null`

      The session's configured budget at the snapshot time, or null when the session has no budget.

  - `BetaManagedAgentsWorkflowRunCreatedEvent object`

    A workflow run was created. A workflow run is background work that the session's agent starts. Emitted once per run, before the run's other `workflow_run.*` events.

    - `type: "workflow_run.created"`

    - `id: string`

      Unique identifier for this event.

    - `description: string or null`

      Description that the agent gave the run, passed on as written, or `null` if it gave none.

    - `name: string`

      Name that the agent gave the run, passed on as written, or a name that the server assigned.

    - `phases: array of BetaManagedAgentsWorkflowRunPhase`

      The phases that the run's plan declares, in the plan's order. Can be empty.

      - `id: string`

        Unique identifier for the phase.

      - `description: string or null`

        Description that the agent gave the phase, passed on as written, or `null` if it gave none.

      - `name: string`

        Name that the agent gave the phase, passed on as written.

    - `processed_at: string`

      Timestamp when this event was processed.

      format: date-time

    - `workflow_run_id: string`

      Identifier of the run. The same value is on all of the run's `workflow_run.*` events.

  - `BetaManagedAgentsWorkflowRunStatusEndedEvent object`

    A workflow run ended. Emitted once per run, as the last of the run's `workflow_run.*` events.

    - `type: "workflow_run.status_ended"`

    - `id: string`

      Unique identifier for this event.

    - `processed_at: string`

      Timestamp when this event was processed.

      format: date-time

    - `result: BetaManagedAgentsWorkflowRunResult`

      How the run ended.

      - `BetaManagedAgentsWorkflowRunResultCompleted object`

        The run's plan, a program that the agent wrote, finished. This does not say whether the work succeeded.

        - `type: "completed"`

      - `BetaManagedAgentsWorkflowRunResultErrorObject object`

        The run failed or reached its time limit.

        - `type: "error"`

        - `error: BetaManagedAgentsWorkflowRunErrorObject`

          Why the run did not finish.

          - `BetaManagedAgentsTimeoutWorkflowRunErrorObject object`

            The run reached its time limit.

            - `type: "timeout_error"`

            - `message: string`

              Short explanation written by the server. It never contains content from the run or its agents.

          - `BetaManagedAgentsProgramWorkflowRunErrorObject object`

            The plan, a program that the agent wrote, failed, or the server refused it.

            - `type: "program_error"`

            - `message: string`

              Short explanation written by the server. It never contains content from the run or its agents.

          - `BetaManagedAgentsUnknownWorkflowRunErrorObject object`

            A failure that has no type of its own.

            - `type: "unknown_error"`

            - `message: string`

              Short explanation written by the server. It never contains content from the run or its agents.

          - `BetaManagedAgentsThreadLimitWorkflowRunErrorObject object`

            The run exceeded the limit on the number of threads that a run can create.

            - `type: "thread_limit_error"`

            - `message: string`

              Short explanation written by the server. It never contains content from the run or its agents.

          - `BetaManagedAgentsMaxWorkflowRunsWorkflowRunErrorObject object`

            No run was created, because the session was at its limit of open workflow runs, which are runs that have not ended. Only `workflow_run.error` carries this type.

            - `type: "max_workflow_runs_error"`

            - `message: string`

              Short explanation written by the server. It never contains content from the run or its agents.

      - `BetaManagedAgentsWorkflowRunResultStopped object`

        The agent stopped the run.

        - `type: "stopped"`

    - `workflow_run_id: string`

      Identifier of the run. The same value is on all of the run's `workflow_run.*` events.

  - `BetaManagedAgentsWorkflowRunPhaseStartedEvent object`

    A workflow run's plan entered a phase.

    - `type: "workflow_run.phase_started"`

    - `id: string`

      Unique identifier for this event.

    - `processed_at: string`

      Timestamp when this event was processed.

      format: date-time

    - `workflow_run_id: string`

      Identifier of the run. The same value is on all of the run's `workflow_run.*` events.

    - `workflow_run_phase_id: string`

      Identifier of the phase, as in `phases` on the run's `workflow_run.created` event.

  - `BetaManagedAgentsWorkflowRunPhaseEndedEvent object`

    A workflow run's plan left a phase, or the run's end closed it. Emitted once for every `workflow_run.phase_started` event, before the run's `workflow_run.status_ended` event. The event does not say whether the plan finished the phase's work, or why it left.

    - `type: "workflow_run.phase_ended"`

    - `id: string`

      Unique identifier for this event.

    - `phase_started_id: string`

      Identifier of the `workflow_run.phase_started` event that opened the phase.

    - `processed_at: string`

      Timestamp when this event was processed.

      format: date-time

    - `workflow_run_id: string`

      Identifier of the run. The same value is on all of the run's `workflow_run.*` events.

    - `workflow_run_phase_id: string`

      Identifier of the phase, as in `phases` on the run's `workflow_run.created` event.

  - `BetaManagedAgentsWorkflowRunStatusRunningEvent object`

    A workflow run is running. Emitted when the run starts to execute, and each time it resumes after being idle. A run that starts idle emits `workflow_run.status_idle` first.

    - `type: "workflow_run.status_running"`

    - `id: string`

      Unique identifier for this event.

    - `processed_at: string`

      Timestamp when this event was processed.

      format: date-time

    - `workflow_run_id: string`

      Identifier of the run. The same value is on all of the run's `workflow_run.*` events.

  - `BetaManagedAgentsWorkflowRunStatusIdleEvent object`

    A workflow run is idle. Emitted each time the run goes idle, whatever the cause. If the run ends while idle, no `workflow_run.status_running` comes between this event and its `workflow_run.status_ended`.

    - `type: "workflow_run.status_idle"`

    - `id: string`

      Unique identifier for this event.

    - `processed_at: string`

      Timestamp when this event was processed.

      format: date-time

    - `workflow_run_id: string`

      Identifier of the run. The same value is on all of the run's `workflow_run.*` events.

  - `BetaManagedAgentsWorkflowRunErrorEvent object`

    A workflow run met an error, or an error kept a run from being created. A run that ends with a `result.type` of `error` emits this event before its `workflow_run.status_ended`, with the same `error`.

    - `type: "workflow_run.error"`

    - `id: string`

      Unique identifier for this event.

    - `error: BetaManagedAgentsWorkflowRunErrorObject`

      Why the run did not finish, or was not created.

    - `processed_at: string`

      Timestamp when this event was processed.

      format: date-time

    - `workflow_run_id: string or null`

      Identifier of the run that met the error, or `null` when the error kept a run from being created.

### Beta Managed Agents Session Event Type

- `BetaManagedAgentsSessionEventType = "user.message" or "user.interrupt" or "user.tool_confirmation" or 38 more`

  The `type` of a session event.

  - `"user.message"`

  - `"user.interrupt"`

  - `"user.tool_confirmation"`

  - `"user.custom_tool_result"`

  - `"agent.custom_tool_use"`

  - `"agent.message"`

  - `"agent.thinking"`

  - `"agent.mcp_tool_use"`

  - `"agent.mcp_tool_result"`

  - `"agent.tool_use"`

  - `"agent.tool_result"`

  - `"agent.thread_message_received"`

  - `"agent.thread_message_sent"`

  - `"agent.thread_context_compacted"`

  - `"session.error"`

  - `"session.status_rescheduled"`

  - `"session.status_running"`

  - `"session.status_idle"`

  - `"session.status_terminated"`

  - `"session.thread_created"`

  - `"span.outcome_evaluation_start"`

  - `"span.outcome_evaluation_end"`

  - `"span.model_request_start"`

  - `"span.model_request_end"`

  - `"span.outcome_evaluation_ongoing"`

  - `"user.define_outcome"`

  - `"session.thread_status_running"`

  - `"session.thread_status_idle"`

  - `"session.thread_status_terminated"`

  - `"user.tool_result"`

  - `"session.thread_status_rescheduled"`

  - `"session.updated"`

  - `"system.message"`

  - `"session.usage"`

  - `"workflow_run.created"`

  - `"workflow_run.status_running"`

  - `"workflow_run.status_idle"`

  - `"workflow_run.status_ended"`

  - `"workflow_run.error"`

  - `"workflow_run.phase_started"`

  - `"workflow_run.phase_ended"`

### Beta Managed Agents Session Refusal

- `BetaManagedAgentsSessionRefusal object`

  The turn ended because the model's response was refused, for example by a safety classifier.

  - `type: "refusal"`

### Beta Managed Agents Session Refusal Stop Details

- `BetaManagedAgentsSessionRefusalStopDetails object`

  Structured information about a refusal.

  - `type: "refusal"`

  - `category: "cyber" or "bio" or "frontier_llm" or 3 more or null`

    The policy category that triggered the refusal, or `null` when there is no named category. New values can be added over time.

    - `"cyber"`

    - `"bio"`

    - `"frontier_llm"`

    - `"reasoning_extraction"`

    - `"general_harms"`

    - `"cryptanalysis"`

  - `explanation: string or null`

    Human-readable explanation of the refusal, or `null` when none is available. The wording can change, so do not parse it.

### Beta Managed Agents Session Requires Action

- `BetaManagedAgentsSessionRequiresAction object`

  The agent is idle waiting on one or more blocking user-input events (tool confirmation, custom tool result, etc.). Resolving all of them transitions the session back to running. If the session has `async_tools` enabled, it can also go back to running after some of them are resolved, after an accepted `user.message`, or with no input from the client.

  - `type: "requires_action"`

  - `event_ids: array of string`

    The ids of events the agent is blocked on. Resolving fewer than all re-emits `session.status_idle` with the remainder. If the session has `async_tools` enabled, it can go to `running` first, and the next idle event can list other ids. Several idle events can list the same id, so execute each call only once.

### Beta Managed Agents Session Retries Exhausted

- `BetaManagedAgentsSessionRetriesExhausted object`

  The turn ended because repeated errors exhausted the retry budget or an error escalated to `retry_status: 'exhausted'`.

  - `type: "retries_exhausted"`

### Beta Managed Agents Session Status Idle Event

- `BetaManagedAgentsSessionStatusIdleEvent object`

  Indicates the agent has paused and is awaiting user input.

  - `type: "session.status_idle"`

  - `id: string`

    Unique identifier for this event.

  - `processed_at: string`

    Timestamp of status change.

    format: date-time

  - `stop_details: BetaManagedAgentsSessionRefusalStopDetails or null`

    Structured information about why the session stopped. `null` when there is nothing more to report.

    - `type: "refusal"`

    - `category: "cyber" or "bio" or "frontier_llm" or 3 more or null`

      The policy category that triggered the refusal, or `null` when there is no named category. New values can be added over time.

      - `"cyber"`

      - `"bio"`

      - `"frontier_llm"`

      - `"reasoning_extraction"`

      - `"general_harms"`

      - `"cryptanalysis"`

    - `explanation: string or null`

      Human-readable explanation of the refusal, or `null` when none is available. The wording can change, so do not parse it.

  - `stop_reason: BetaManagedAgentsSessionEndTurn or BetaManagedAgentsSessionRequiresAction or BetaManagedAgentsSessionRetriesExhausted or 2 more`

    - `BetaManagedAgentsSessionEndTurn object`

      The agent completed its turn naturally and is ready for the next user message.

      - `type: "end_turn"`

    - `BetaManagedAgentsSessionRequiresAction object`

      The agent is idle waiting on one or more blocking user-input events (tool confirmation, custom tool result, etc.). Resolving all of them transitions the session back to running. If the session has `async_tools` enabled, it can also go back to running after some of them are resolved, after an accepted `user.message`, or with no input from the client.

      - `type: "requires_action"`

      - `event_ids: array of string`

        The ids of events the agent is blocked on. Resolving fewer than all re-emits `session.status_idle` with the remainder. If the session has `async_tools` enabled, it can go to `running` first, and the next idle event can list other ids. Several idle events can list the same id, so execute each call only once.

    - `BetaManagedAgentsSessionRetriesExhausted object`

      The turn ended because repeated errors exhausted the retry budget or an error escalated to `retry_status: 'exhausted'`.

      - `type: "retries_exhausted"`

    - `BetaManagedAgentsSessionBudgetReached object`

      The agent stopped because the session's tracked list cost reached its budget, or because its usage includes a model with no list price (which the budget cannot measure). Raise the budget to continue — or, if raising is rejected because a model has no list price, remove the budget.

      - `type: "budget_reached"`

    - `BetaManagedAgentsSessionRefusal object`

      The turn ended because the model's response was refused, for example by a safety classifier.

      - `type: "refusal"`

### Beta Managed Agents Session Status Rescheduled Event

- `BetaManagedAgentsSessionStatusRescheduledEvent object`

  Indicates the session is recovering from an error state and is rescheduled for execution.

  - `type: "session.status_rescheduled"`

  - `id: string`

    Unique identifier for this event.

  - `processed_at: string`

    Timestamp of status change.

    format: date-time

### Beta Managed Agents Session Status Running Event

- `BetaManagedAgentsSessionStatusRunningEvent object`

  Indicates the session is actively running and the agent is working.

  - `type: "session.status_running"`

  - `id: string`

    Unique identifier for this event.

  - `processed_at: string`

    Timestamp of status change.

    format: date-time

### Beta Managed Agents Session Status Terminated Event

- `BetaManagedAgentsSessionStatusTerminatedEvent object`

  Indicates the session has terminated, either due to an error or completion.

  - `type: "session.status_terminated"`

  - `id: string`

    Unique identifier for this event.

  - `processed_at: string`

    Timestamp of status change.

    format: date-time

### Beta Managed Agents Session Thread Created Event

- `BetaManagedAgentsSessionThreadCreatedEvent object`

  Emitted when a child thread is created. Written to the parent thread's output stream so clients observing the session see child creation.

  - `type: "session.thread_created"`

  - `id: string`

    Unique identifier for this event.

  - `agent_name: string`

    Name of the callable agent the thread runs.

  - `processed_at: string`

    Timestamp when the thread was created.

    format: date-time

  - `session_thread_id: string`

    Public `sthr_` ID of the newly created thread.

  - `workflow_run_id: string or null`

    Identifier of the workflow run that created the thread, or `null` for any other thread.

### Beta Managed Agents Session Thread Status Idle Event

- `BetaManagedAgentsSessionThreadStatusIdleEvent object`

  A session thread has yielded and is awaiting input. Emitted on the thread's own stream and cross-posted to the primary stream for child threads.

  - `type: "session.thread_status_idle"`

  - `id: string`

    Unique identifier for this event.

  - `agent_name: string`

    Name of the agent the thread runs.

  - `processed_at: string`

    Timestamp of the status transition.

    format: date-time

  - `session_thread_id: string`

    Public sthr_ ID of the thread that went idle.

  - `stop_details: BetaManagedAgentsSessionRefusalStopDetails or null`

    Structured information about why the thread stopped. `null` when there is nothing more to report.

    - `type: "refusal"`

    - `category: "cyber" or "bio" or "frontier_llm" or 3 more or null`

      The policy category that triggered the refusal, or `null` when there is no named category. New values can be added over time.

      - `"cyber"`

      - `"bio"`

      - `"frontier_llm"`

      - `"reasoning_extraction"`

      - `"general_harms"`

      - `"cryptanalysis"`

    - `explanation: string or null`

      Human-readable explanation of the refusal, or `null` when none is available. The wording can change, so do not parse it.

  - `stop_reason: BetaManagedAgentsSessionEndTurn or BetaManagedAgentsSessionRequiresAction or BetaManagedAgentsSessionRetriesExhausted or 2 more`

    - `BetaManagedAgentsSessionEndTurn object`

      The agent completed its turn naturally and is ready for the next user message.

      - `type: "end_turn"`

    - `BetaManagedAgentsSessionRequiresAction object`

      The agent is idle waiting on one or more blocking user-input events (tool confirmation, custom tool result, etc.). Resolving all of them transitions the session back to running. If the session has `async_tools` enabled, it can also go back to running after some of them are resolved, after an accepted `user.message`, or with no input from the client.

      - `type: "requires_action"`

      - `event_ids: array of string`

        The ids of events the agent is blocked on. Resolving fewer than all re-emits `session.status_idle` with the remainder. If the session has `async_tools` enabled, it can go to `running` first, and the next idle event can list other ids. Several idle events can list the same id, so execute each call only once.

    - `BetaManagedAgentsSessionRetriesExhausted object`

      The turn ended because repeated errors exhausted the retry budget or an error escalated to `retry_status: 'exhausted'`.

      - `type: "retries_exhausted"`

    - `BetaManagedAgentsSessionBudgetReached object`

      The agent stopped because the session's tracked list cost reached its budget, or because its usage includes a model with no list price (which the budget cannot measure). Raise the budget to continue — or, if raising is rejected because a model has no list price, remove the budget.

      - `type: "budget_reached"`

    - `BetaManagedAgentsSessionRefusal object`

      The turn ended because the model's response was refused, for example by a safety classifier.

      - `type: "refusal"`

### Beta Managed Agents Session Thread Status Rescheduled Event

- `BetaManagedAgentsSessionThreadStatusRescheduledEvent object`

  A session thread hit a transient error and is retrying automatically. Emitted on the thread's own stream and cross-posted to the primary stream for child threads.

  - `type: "session.thread_status_rescheduled"`

  - `id: string`

    Unique identifier for this event.

  - `agent_name: string`

    Name of the agent the thread runs.

  - `processed_at: string`

    Timestamp of the status transition.

    format: date-time

  - `session_thread_id: string`

    Public sthr_ ID of the thread that is retrying.

### Beta Managed Agents Session Thread Status Running Event

- `BetaManagedAgentsSessionThreadStatusRunningEvent object`

  A session thread has begun executing. Emitted on the thread's own stream and cross-posted to the primary stream for child threads.

  - `type: "session.thread_status_running"`

  - `id: string`

    Unique identifier for this event.

  - `agent_name: string`

    Name of the agent the thread runs.

  - `processed_at: string`

    Timestamp of the status transition.

    format: date-time

  - `session_thread_id: string`

    Public sthr_ ID of the thread that started running.

### Beta Managed Agents Session Thread Status Terminated Event

- `BetaManagedAgentsSessionThreadStatusTerminatedEvent object`

  A session thread has terminated and will accept no further input. Emitted on the thread's own stream and cross-posted to the primary stream for child threads.

  - `type: "session.thread_status_terminated"`

  - `id: string`

    Unique identifier for this event.

  - `agent_name: string`

    Name of the agent the thread runs.

  - `processed_at: string`

    Timestamp of the status transition.

    format: date-time

  - `session_thread_id: string`

    Public sthr_ ID of the thread that terminated.

### Beta Managed Agents Session Usage Snapshot

- `BetaManagedAgentsSessionUsageSnapshot object`

  Point-in-time snapshot of a session's cumulative usage.

  - `active_seconds: optional number`

    Cumulative time in seconds during which the session had at least one thread in running status. Overlapping activity from concurrent threads is counted once. This is the duration the session's runtime cost is priced on.

    format: double

  - `cache_creation: optional BetaManagedAgentsCacheCreationUsage`

    Tokens used to create prompt cache entries, broken down by cache TTL.

    - `ephemeral_1h_input_tokens: optional number`

      Tokens used to create 1-hour ephemeral cache entries.

      format: int64

    - `ephemeral_5m_input_tokens: optional number`

      Tokens used to create 5-minute ephemeral cache entries.

      format: int64

  - `cache_read_input_tokens: optional number`

    Total tokens read from prompt cache.

    format: int64

  - `input_tokens: optional number`

    Total input tokens consumed across all turns.

    format: int64

  - `list_cost: optional BetaMonetaryAmount`

    Cumulative list cost of the session across all turns, priced at public list rates.

    - `amount: string`

      Amount in minor units of the currency, as an integer decimal string with no leading zeros: "2500" is $25.00 and "50" is fifty cents. A string rather than a number so no float rounding is ever applied.

      maxLength: 19, pattern: ^(0|[1-9]\d*)$

    - `currency: BetaCurrency`

      Uppercase ISO-4217 currency code. `USD` is the only currency currently supported; the accepted set is closed and grows only when a new currency is priced.

  - `output_tokens: optional number`

    Total output tokens generated across all turns.

    format: int64

  - `server_tool_use: optional BetaManagedAgentsServerToolUsage`

    Cumulative server-executed tool usage across all turns.

    - `web_fetch_requests: optional number`

      Number of server-executed web fetch requests.

      format: int32

    - `web_search_requests: optional number`

      Number of server-executed web search requests.

      format: int32

### Beta Managed Agents Span Model Request End Event

- `BetaManagedAgentsSpanModelRequestEndEvent object`

  Emitted when a model request completes.

  - `type: "span.model_request_end"`

  - `id: string`

    Unique identifier for this event.

  - `is_error: boolean or null`

    Whether the model request resulted in an error.

  - `model_request_start_id: string`

    The id of the corresponding `span.model_request_start` event.

  - `model_usage: BetaManagedAgentsSpanModelUsage`

    Token usage for this model request.

    - `cache_creation_input_tokens: number`

      Tokens used to create prompt cache in this request.

      format: int32

    - `cache_read_input_tokens: number`

      Tokens read from prompt cache in this request.

      format: int32

    - `input_tokens: number`

      Input tokens consumed by this request.

      format: int32

    - `output_tokens: number`

      Output tokens generated by this request.

      format: int32

    - `speed: optional "standard" or "fast" or null`

      Inference speed tier this request actually ran at. Mirrors `usage.speed` on /v1/messages. Only present when the fast-mode beta is active.

      - `"standard"`

      - `"fast"`

  - `processed_at: string`

    Timestamp when the model request completed.

    format: date-time

### Beta Managed Agents Span Model Request Start Event

- `BetaManagedAgentsSpanModelRequestStartEvent object`

  Emitted when a model request is initiated by the agent.

  - `type: "span.model_request_start"`

  - `id: string`

    Unique identifier for this event.

  - `processed_at: string`

    Timestamp when the model request started.

    format: date-time

### Beta Managed Agents Span Model Usage

- `BetaManagedAgentsSpanModelUsage object`

  Token usage for a single model request.

  - `cache_creation_input_tokens: number`

    Tokens used to create prompt cache in this request.

    format: int32

  - `cache_read_input_tokens: number`

    Tokens read from prompt cache in this request.

    format: int32

  - `input_tokens: number`

    Input tokens consumed by this request.

    format: int32

  - `output_tokens: number`

    Output tokens generated by this request.

    format: int32

  - `speed: optional "standard" or "fast" or null`

    Inference speed tier this request actually ran at. Mirrors `usage.speed` on /v1/messages. Only present when the fast-mode beta is active.

    - `"standard"`

    - `"fast"`

### Beta Managed Agents Span Outcome Evaluation End Event

- `BetaManagedAgentsSpanOutcomeEvaluationEndEvent object`

  Emitted when an outcome evaluation cycle completes. Carries the verdict and aggregate token usage. A verdict of `needs_revision` means another evaluation cycle follows; `satisfied`, `max_iterations_reached`, `failed`, or `interrupted` are terminal — no further evaluation cycles follow.

  - `type: "span.outcome_evaluation_end"`

  - `id: string`

    Unique identifier for this event.

  - `explanation: string`

    Human-readable explanation of the verdict. For `needs_revision`, describes which criteria failed and why.

  - `iteration: number`

    0-indexed revision cycle, matching the corresponding `span.outcome_evaluation_start`.

    format: int32

  - `outcome_evaluation_start_id: string`

    The id of the corresponding `span.outcome_evaluation_start` event.

  - `outcome_id: string`

    The `outc_` ID of the outcome being evaluated.

  - `processed_at: string`

    Timestamp when outcome evaluation ended.

    format: date-time

  - `result: string`

    Evaluation verdict. 'satisfied': criteria met, session goes idle. 'needs_revision': criteria not met, another revision cycle follows. 'max_iterations_reached': evaluation budget exhausted with criteria still unmet — one final acknowledgment turn follows before the session goes idle, but no further evaluation runs. 'failed': grader determined the rubric does not apply to the deliverables. 'interrupted': user sent an interrupt while evaluation was in progress.

  - `usage: BetaManagedAgentsSpanModelUsage`

    Aggregate token usage for this evaluation cycle. Sums across all grader model requests within the cycle.

    - `cache_creation_input_tokens: number`

      Tokens used to create prompt cache in this request.

      format: int32

    - `cache_read_input_tokens: number`

      Tokens read from prompt cache in this request.

      format: int32

    - `input_tokens: number`

      Input tokens consumed by this request.

      format: int32

    - `output_tokens: number`

      Output tokens generated by this request.

      format: int32

    - `speed: optional "standard" or "fast" or null`

      Inference speed tier this request actually ran at. Mirrors `usage.speed` on /v1/messages. Only present when the fast-mode beta is active.

      - `"standard"`

      - `"fast"`

### Beta Managed Agents Span Outcome Evaluation Ongoing Event

- `BetaManagedAgentsSpanOutcomeEvaluationOngoingEvent object`

  Periodic heartbeat emitted while an outcome evaluation cycle is in progress. Distinguishes 'evaluation is actively running' from 'evaluation is stuck' between the corresponding `span.outcome_evaluation_start` and `span.outcome_evaluation_end` events.

  - `type: "span.outcome_evaluation_ongoing"`

  - `id: string`

    Unique identifier for this event.

  - `iteration: number`

    0-indexed revision cycle, matching the corresponding `span.outcome_evaluation_start`.

    format: int32

  - `outcome_id: string`

    The `outc_` ID of the outcome being evaluated.

  - `processed_at: string`

    Timestamp when this heartbeat was emitted.

    format: date-time

### Beta Managed Agents Span Outcome Evaluation Start Event

- `BetaManagedAgentsSpanOutcomeEvaluationStartEvent object`

  Emitted when an outcome evaluation cycle begins.

  - `type: "span.outcome_evaluation_start"`

  - `id: string`

    Unique identifier for this event.

  - `iteration: number`

    0-indexed revision cycle. 0 is the first evaluation; 1 is the re-evaluation after the first revision; etc.

    format: int32

  - `outcome_id: string`

    The `outc_` ID of the outcome being evaluated.

  - `processed_at: string`

    Timestamp when outcome evaluation started.

    format: date-time

### Beta Managed Agents Stream Session Events

- `BetaManagedAgentsStreamSessionEvents = BetaManagedAgentsUserMessageEvent or BetaManagedAgentsUserInterruptEvent or BetaManagedAgentsUserToolConfirmationEvent or 41 more`

  Server-sent event in the session stream.

  - `BetaManagedAgentsUserMessageEvent object`

    A user message event in the session conversation.

    - `type: "user.message"`

    - `id: string`

      Unique identifier for this event.

    - `content: array of BetaManagedAgentsTextBlock or BetaManagedAgentsImageBlock or BetaManagedAgentsDocumentBlock or BetaManagedAgentsRedactedBlock`

      Array of content blocks comprising the user message.

      - `BetaManagedAgentsTextBlock object`

        Regular text content.

        - `type: "text"`

        - `text: string`

          The text content.

          minLength: 1

      - `BetaManagedAgentsImageBlock object`

        Image content specified directly as base64 data or as a reference via a URL.

        - `type: "image"`

        - `source: BetaManagedAgentsBase64ImageSource or BetaManagedAgentsURLImageSource or BetaManagedAgentsFileImageSource`

          The source of the image data.

          - `BetaManagedAgentsBase64ImageSource object`

            Base64-encoded image data.

            - `type: "base64"`

            - `data: string`

              Base64-encoded image data.

              minLength: 1

            - `media_type: string`

              MIME type of the image (e.g., "image/png", "image/jpeg", "image/gif", "image/webp").

              minLength: 1

          - `BetaManagedAgentsURLImageSource object`

            Image referenced by URL.

            - `type: "url"`

            - `url: string`

              URL of the image to fetch.

              minLength: 1

          - `BetaManagedAgentsFileImageSource object`

            Image referenced by file ID.

            - `type: "file"`

            - `file_id: string`

              ID of a previously uploaded file.

              minLength: 1

      - `BetaManagedAgentsDocumentBlock object`

        Document content, either specified directly as base64 data, as text, or as a reference via a URL.

        - `type: "document"`

        - `source: BetaManagedAgentsBase64DocumentSource or BetaManagedAgentsPlainTextDocumentSource or BetaManagedAgentsURLDocumentSource or BetaManagedAgentsFileDocumentSource`

          The source of the document data.

          - `BetaManagedAgentsBase64DocumentSource object`

            Base64-encoded document data.

            - `type: "base64"`

            - `data: string`

              Base64-encoded document data.

              minLength: 1

            - `media_type: string`

              MIME type of the document (e.g., "application/pdf").

              minLength: 1

          - `BetaManagedAgentsPlainTextDocumentSource object`

            Plain text document content.

            - `type: "text"`

            - `data: string`

              The plain text content.

              minLength: 1

            - `media_type: "text/plain"`

              MIME type of the text content. Must be "text/plain".

          - `BetaManagedAgentsURLDocumentSource object`

            Document referenced by URL.

            - `type: "url"`

            - `url: string`

              URL of the document to fetch.

              minLength: 1

          - `BetaManagedAgentsFileDocumentSource object`

            Document referenced by file ID.

            - `type: "file"`

            - `file_id: string`

              ID of a previously uploaded file.

              minLength: 1

        - `context: optional string or null`

          Additional context about the document for the model.

        - `title: optional string or null`

          The title of the document.

      - `BetaManagedAgentsRedactedBlock object`

        Placeholder for content withheld by Anthropic model policy.

        - `type: "redacted"`

    - `processed_at: optional string or null`

      Timestamp when the agent finished processing this message.

      format: date-time

  - `BetaManagedAgentsUserInterruptEvent object`

    An interrupt event that pauses agent execution and returns control to the user.

    - `type: "user.interrupt"`

    - `id: string`

      Unique identifier for this event.

    - `processed_at: optional string or null`

      Timestamp when the interrupt was processed.

      format: date-time

    - `session_thread_id: optional string or null`

      If absent, interrupts every non-archived thread in a multiagent session (or the primary alone in a single-agent session). If present, interrupts only the named thread.

  - `BetaManagedAgentsUserToolConfirmationEvent object`

    A tool confirmation event that approves or denies a pending tool execution.

    - `type: "user.tool_confirmation"`

    - `id: string`

      Unique identifier for this event.

    - `result: "allow" or "deny"`

      The confirmation result: 'allow' or 'deny'.

      - `"allow"`

      - `"deny"`

    - `tool_use_id: string`

      The id of the `agent.tool_use`, `agent.mcp_tool_use` or `agent.custom_tool_use` event this confirmation answers. That event has `evaluated_permission` `ask`. A `session.status_idle` [event's](https://platform.claude.com/docs/en/api/beta/sessions/events/list?sdk=http#beta_managed_agents_session_requires_action.event_ids) `stop_reason.event_ids` field can also list the id, but that event can come much later, or never.

    - `deny_message: optional string or null`

      Optional message providing context for a 'deny' decision. Only allowed when result is 'deny'.

      maxLength: 10000

    - `processed_at: optional string or null`

      Timestamp when the confirmation was processed.

      format: date-time

    - `session_thread_id: optional string or null`

      Set by the server to the subagent thread this confirmation was routed to. Omitted when it was routed to the primary thread.

  - `BetaManagedAgentsUserCustomToolResultEvent object`

    Event sent by the client providing the result of a custom tool execution.

    - `type: "user.custom_tool_result"`

    - `id: string`

      Unique identifier for this event.

    - `custom_tool_use_id: string`

      The id of the `agent.custom_tool_use` event this result corresponds to. A `session.status_idle` [event's](https://platform.claude.com/docs/en/api/beta/sessions/events/list?sdk=http#beta_managed_agents_session_requires_action.event_ids) `stop_reason.event_ids` field can also list the id, but that event can come much later, or never.

    - `content: optional array of BetaManagedAgentsTextBlock or BetaManagedAgentsImageBlock or BetaManagedAgentsDocumentBlock or BetaManagedAgentsSearchResultBlock`

      The result content returned by the tool.

      - `BetaManagedAgentsTextBlock object`

        Regular text content.

      - `BetaManagedAgentsImageBlock object`

        Image content specified directly as base64 data or as a reference via a URL.

      - `BetaManagedAgentsDocumentBlock object`

        Document content, either specified directly as base64 data, as text, or as a reference via a URL.

      - `BetaManagedAgentsSearchResultBlock object`

        A block containing a web search result.

        - `type: "search_result"`

        - `citations: BetaManagedAgentsSearchResultCitations`

          Citation settings for this search result.

          - `enabled: boolean`

            Whether citations are enabled for this search result.

        - `content: array of BetaManagedAgentsSearchResultContent`

          Array of text content blocks from the search result.

          - `type: "text"`

          - `text: string`

            The text content.

            minLength: 1

        - `source: string`

          The URL source of the search result.

          minLength: 1

        - `title: string`

          The title of the search result.

          minLength: 1

    - `is_error: optional boolean or null`

      Whether the tool execution resulted in an error.

    - `processed_at: optional string or null`

      Timestamp when this result was processed.

      format: date-time

    - `session_thread_id: optional string or null`

      Set by the server to the subagent thread this result was routed to. Omitted when it was routed to the primary thread.

  - `BetaManagedAgentsAgentCustomToolUseEvent object`

    Event emitted when the agent calls a custom tool. When `evaluated_permission` is present, act on it as soon as this event arrives, without waiting for `session.status_idle`: on `allow`, run the tool and send `user.custom_tool_result`; on `ask`, send `user.tool_confirmation`; on `deny`, do not run the tool. The session stays `running` while it has other work to do, so an idle event for this call can come much later, or never. When `evaluated_permission` is absent, no decision is shown and the server may have refused the call: run it only once a `session.status_idle` lists its id in `stop_reason.event_ids`, even if that takes a long time or never happens. In either case, the server can close a call before the client answers it, for example at an interrupt: a result for this event's id that the client did not send then appears on the thread that made the call. The call is then over: do not start the tool, stop it if it is running, and send nothing more for this id.

    - `type: "agent.custom_tool_use"`

    - `id: string`

      Unique identifier for this event.

    - `input: map[unknown]`

      Input parameters for the tool call.

    - `name: string`

      Name of the custom tool being called.

    - `processed_at: string`

      Timestamp when this tool use was processed.

      format: date-time

    - `evaluated_permission: optional BetaManagedAgentsAgentEvaluatedPermission`

      The server's permission decision for this call. allow: the call waits for the client to run the tool and send `user.custom_tool_result`. ask: the call waits for a `user.tool_confirmation` naming this event's id; if the client allows the call, it then runs the tool and sends `user.custom_tool_result` for the same id, and no new `agent.custom_tool_use` event comes for it. deny: the call is not for the client to run; the server closes it with an error result itself, and any result the client sends for this id has no effect. Can be absent, for example on events recorded before custom tools carried a permission policy. An absent value is not a decision, and the server may have refused the call: run such a call only once a `session.status_idle` lists its id in `stop_reason.event_ids`. If `evaluated_permission` is present, do not wait for an idle event.

      - `"allow"`

      - `"ask"`

      - `"deny"`

    - `evaluation: optional BetaManagedAgentsAgentToolEvaluation`

      Which resolved permission_policy produced evaluated_permission: always_allow, always_ask, or auto (with the server's per-invocation judgement). Absent when evaluated_permission is absent, and when the server refused the call before any policy applied (for example, the tool was removed from the session); such a refusal has evaluated_permission deny.

      - `BetaManagedAgentsAgentToolEvaluationAlwaysAllow object`

        The resolved permission_policy was always_allow; accompanies evaluated_permission "allow".

        - `type: "always_allow"`

      - `BetaManagedAgentsAgentToolEvaluationAlwaysAsk object`

        The resolved permission_policy was always_ask; accompanies evaluated_permission "ask".

        - `type: "always_ask"`

      - `BetaManagedAgentsAgentToolEvaluationAuto object`

        The resolved permission_policy was auto: the server judged this invocation individually.

        - `type: "auto"`

        - `evaluated_permission: BetaManagedAgentsAgentAutoEvaluatedPermission`

          The server's judgement for this invocation.

          - `BetaManagedAgentsAgentAutoEvaluatedPermissionAllow object`

            The server judged the invocation safe to execute without client approval.

            - `type: "allow"`

          - `BetaManagedAgentsAgentAutoEvaluatedPermissionAsk object`

            The server reached no judgement; the invocation is held for client approval.

            - `type: "ask"`

            - `reason_code: string`

              The judgement's grounds in registry-bound terms, for client branching and audit rather than end-user display. Open registry; currently "indeterminate" (no judgement was reached). Clients must tolerate values outside this set.

              maxLength: 64

          - `BetaManagedAgentsAgentAutoEvaluatedPermissionDeny object`

            The server judged the invocation high-risk, or reached no judgement and did not hold it for client approval (for example, because the organization is out of credits or has reached a spend limit): it is not executed, and an error tool result is appended in its place.

            - `type: "deny"`

            - `reason_code: string`

              The judgement's grounds in registry-bound terms. Open registry; currently "high_risk" (judged high-risk; the call does not run) and "indeterminate" (no judgement was reached; the call does not run). Clients must tolerate values outside this set.

              maxLength: 64

    - `session_thread_id: optional string or null`

      When set, this event was cross-posted from a subagent's thread to surface its custom tool use on the primary thread's stream. Empty on the thread's own events. Informational only: the server routes the matching `user.custom_tool_result` by `custom_tool_use_id`, so clients do not send it back.

  - `BetaManagedAgentsAgentMessageEvent object`

    An agent response event in the session conversation.

    - `type: "agent.message"`

    - `id: string`

      Unique identifier for this event.

    - `content: array of BetaManagedAgentsTextBlock or BetaManagedAgentsRedactedBlock`

      Array of text blocks comprising the agent response.

      - `BetaManagedAgentsTextBlock object`

        Regular text content.

      - `BetaManagedAgentsRedactedBlock object`

        Placeholder for content withheld by Anthropic model policy.

    - `processed_at: string`

      Timestamp when this response was generated.

      format: date-time

  - `BetaManagedAgentsAgentThinkingEvent object`

    Indicates the agent is making forward progress via extended thinking. A progress signal, not a content carrier.

    - `type: "agent.thinking"`

    - `id: string`

      Unique identifier for this event.

    - `processed_at: string`

      Timestamp when this thinking was produced.

      format: date-time

  - `BetaManagedAgentsAgentMCPToolUseEvent object`

    Event emitted when the agent invokes a tool provided by an MCP server.

    - `type: "agent.mcp_tool_use"`

    - `id: string`

      Unique identifier for this event.

    - `input: map[unknown]`

      Input parameters for the tool call.

    - `mcp_server_name: string`

      Name of the MCP server providing the tool.

    - `name: string`

      Name of the MCP tool being used.

    - `processed_at: string`

      Timestamp when this event was processed.

      format: date-time

    - `evaluated_permission: optional BetaManagedAgentsAgentEvaluatedPermission`

      The evaluated permission policy for this tool invocation.

    - `evaluation: optional BetaManagedAgentsAgentToolEvaluation`

      Which resolved permission_policy produced evaluated_permission: always_allow, always_ask, or auto (with the server's per-invocation judgement). Absent only when the server refused the call before any policy applied (for example, the named tool is not enabled in the session); such a refusal has evaluated_permission deny. An event recorded before this field existed reads as the arm its evaluated_permission implies (always_allow for allow, always_ask for ask).

    - `session_thread_id: optional string or null`

      When set, this event was cross-posted from a subagent's thread to surface its permission request on the primary thread's stream. Empty on the thread's own events. Informational only: the server routes the matching `user.tool_confirmation` by `tool_use_id`, so clients do not send it back.

  - `BetaManagedAgentsAgentMCPToolResultEvent object`

    Event representing the result of an MCP tool execution.

    - `type: "agent.mcp_tool_result"`

    - `id: string`

      Unique identifier for this event.

    - `mcp_tool_use_id: string`

      The id of the `agent.mcp_tool_use` event this result corresponds to.

    - `processed_at: string`

      Timestamp when this event was processed.

      format: date-time

    - `content: optional array of BetaManagedAgentsTextBlock or BetaManagedAgentsImageBlock or BetaManagedAgentsDocumentBlock or BetaManagedAgentsSearchResultBlock`

      The result content returned by the tool.

      - `BetaManagedAgentsTextBlock object`

        Regular text content.

      - `BetaManagedAgentsImageBlock object`

        Image content specified directly as base64 data or as a reference via a URL.

      - `BetaManagedAgentsDocumentBlock object`

        Document content, either specified directly as base64 data, as text, or as a reference via a URL.

      - `BetaManagedAgentsSearchResultBlock object`

        A block containing a web search result.

    - `is_error: optional boolean or null`

      Whether the tool execution resulted in an error.

  - `BetaManagedAgentsAgentToolUseEvent object`

    Event emitted when the agent invokes a built-in agent tool.

    - `type: "agent.tool_use"`

    - `id: string`

      Unique identifier for this event.

    - `input: map[unknown]`

      Input parameters for the tool call.

    - `name: string`

      Name of the agent tool being used.

    - `processed_at: string`

      Timestamp when this event was processed.

      format: date-time

    - `evaluated_permission: optional BetaManagedAgentsAgentEvaluatedPermission`

      The evaluated permission policy for this tool invocation.

    - `evaluation: optional BetaManagedAgentsAgentToolEvaluation`

      Which resolved permission_policy produced evaluated_permission: always_allow, always_ask, or auto (with the server's per-invocation judgement). Absent only when the server refused the call before any policy applied (for example, the named tool is not enabled in the session); such a refusal has evaluated_permission deny. An event recorded before this field existed reads as the arm its evaluated_permission implies (always_allow for allow, always_ask for ask).

    - `session_thread_id: optional string or null`

      When set, this event was cross-posted from a subagent's thread to surface its permission request on the primary thread's stream. Empty on the thread's own events. Informational only: the server routes the matching `user.tool_confirmation` or `user.tool_result` by `tool_use_id`, so clients do not send it back.

  - `BetaManagedAgentsAgentToolResultEvent object`

    Event representing the result of an agent tool execution.

    - `type: "agent.tool_result"`

    - `id: string`

      Unique identifier for this event.

    - `processed_at: string`

      Timestamp when this event was processed.

      format: date-time

    - `tool_use_id: string`

      The id of the `agent.tool_use` event this result corresponds to.

    - `content: optional array of BetaManagedAgentsTextBlock or BetaManagedAgentsImageBlock or BetaManagedAgentsDocumentBlock or BetaManagedAgentsSearchResultBlock`

      The result content returned by the tool.

      - `BetaManagedAgentsTextBlock object`

        Regular text content.

      - `BetaManagedAgentsImageBlock object`

        Image content specified directly as base64 data or as a reference via a URL.

      - `BetaManagedAgentsDocumentBlock object`

        Document content, either specified directly as base64 data, as text, or as a reference via a URL.

      - `BetaManagedAgentsSearchResultBlock object`

        A block containing a web search result.

    - `is_error: optional boolean or null`

      Whether the tool execution resulted in an error.

  - `BetaManagedAgentsAgentThreadMessageReceivedEvent object`

    Delivery event written to the target thread's input stream when an agent-to-agent message arrives.

    - `type: "agent.thread_message_received"`

    - `id: string`

      Unique identifier for this event.

    - `content: array of BetaManagedAgentsTextBlock or BetaManagedAgentsImageBlock or BetaManagedAgentsDocumentBlock or BetaManagedAgentsRedactedBlock`

      Message content blocks.

      - `BetaManagedAgentsTextBlock object`

        Regular text content.

      - `BetaManagedAgentsImageBlock object`

        Image content specified directly as base64 data or as a reference via a URL.

      - `BetaManagedAgentsDocumentBlock object`

        Document content, either specified directly as base64 data, as text, or as a reference via a URL.

      - `BetaManagedAgentsRedactedBlock object`

        Placeholder for content withheld by Anthropic model policy.

    - `from_session_thread_id: string`

      Public `sthr_` ID of the thread that sent the message.

    - `processed_at: string`

      Timestamp when the message was received.

      format: date-time

    - `from_agent_name: optional string or null`

      Name of the callable agent this message came from. Absent when received from the primary agent.

  - `BetaManagedAgentsAgentThreadMessageSentEvent object`

    Observability event emitted to the sender's output stream when an agent-to-agent message is sent.

    - `type: "agent.thread_message_sent"`

    - `id: string`

      Unique identifier for this event.

    - `content: array of BetaManagedAgentsTextBlock or BetaManagedAgentsImageBlock or BetaManagedAgentsDocumentBlock or BetaManagedAgentsRedactedBlock`

      Message content blocks.

      - `BetaManagedAgentsTextBlock object`

        Regular text content.

      - `BetaManagedAgentsImageBlock object`

        Image content specified directly as base64 data or as a reference via a URL.

      - `BetaManagedAgentsDocumentBlock object`

        Document content, either specified directly as base64 data, as text, or as a reference via a URL.

      - `BetaManagedAgentsRedactedBlock object`

        Placeholder for content withheld by Anthropic model policy.

    - `processed_at: string`

      Timestamp when the message was sent.

      format: date-time

    - `to_session_thread_id: string`

      Public `sthr_` ID of the thread the message was sent to.

    - `to_agent_name: optional string or null`

      Name of the callable agent this message was sent to. Absent when sent to the primary agent.

  - `BetaManagedAgentsAgentThreadContextCompactedEvent object`

    Indicates that context compaction (summarization) occurred during the session.

    - `type: "agent.thread_context_compacted"`

    - `id: string`

      Unique identifier for this event.

    - `processed_at: string`

      Timestamp when compaction was processed.

      format: date-time

  - `BetaManagedAgentsSessionErrorEvent object`

    An error event indicating a problem occurred during session execution.

    - `type: "session.error"`

    - `id: string`

      Unique identifier for this event.

    - `error: BetaManagedAgentsUnknownErrorObject or BetaManagedAgentsModelOverloadedErrorObject or BetaManagedAgentsModelRateLimitedErrorObject or 17 more`

      - `BetaManagedAgentsUnknownErrorObject object`

        An unknown or unexpected error occurred during session execution. A fallback variant; clients that don't recognize a new error code can match on `retry_status` and `message` alone.

        - `type: "unknown_error"`

        - `message: string`

          Human-readable error description.

        - `retry_status: BetaManagedAgentsRetryStatusRetrying or BetaManagedAgentsRetryStatusExhausted or BetaManagedAgentsRetryStatusTerminal`

          What the client should do next.

          - `BetaManagedAgentsRetryStatusRetrying object`

            The server is retrying automatically. Client should wait; the same error type may fire again as retrying, then once as exhausted when the retry budget runs out.

            - `type: "retrying"`

          - `BetaManagedAgentsRetryStatusExhausted object`

            This turn is dead and the session returns to idle. Client may send a new prompt. User messages that the agent has not yet read stay queued for a later turn. If the session has `async_tools` enabled, it can stay `running` with no time limit. The client can send a new prompt before it goes idle, which can end open tool calls. It can also go idle with `requires_action` if a tool call still waits on the client.

            - `type: "exhausted"`

          - `BetaManagedAgentsRetryStatusTerminal object`

            The session encountered a terminal error and will transition to `terminated` state.

            - `type: "terminal"`

      - `BetaManagedAgentsModelOverloadedErrorObject object`

        The model is currently overloaded. Emitted after automatic retries are exhausted.

        - `type: "model_overloaded_error"`

        - `message: string`

          Human-readable error description.

        - `retry_status: BetaManagedAgentsRetryStatusRetrying or BetaManagedAgentsRetryStatusExhausted or BetaManagedAgentsRetryStatusTerminal`

          What the client should do next.

          - `BetaManagedAgentsRetryStatusRetrying object`

            The server is retrying automatically. Client should wait; the same error type may fire again as retrying, then once as exhausted when the retry budget runs out.

          - `BetaManagedAgentsRetryStatusExhausted object`

            This turn is dead and the session returns to idle. Client may send a new prompt. User messages that the agent has not yet read stay queued for a later turn. If the session has `async_tools` enabled, it can stay `running` with no time limit. The client can send a new prompt before it goes idle, which can end open tool calls. It can also go idle with `requires_action` if a tool call still waits on the client.

          - `BetaManagedAgentsRetryStatusTerminal object`

            The session encountered a terminal error and will transition to `terminated` state.

      - `BetaManagedAgentsModelRateLimitedErrorObject object`

        The model request was rate-limited.

        - `type: "model_rate_limited_error"`

        - `message: string`

          Human-readable error description.

        - `retry_status: BetaManagedAgentsRetryStatusRetrying or BetaManagedAgentsRetryStatusExhausted or BetaManagedAgentsRetryStatusTerminal`

          What the client should do next.

          - `BetaManagedAgentsRetryStatusRetrying object`

            The server is retrying automatically. Client should wait; the same error type may fire again as retrying, then once as exhausted when the retry budget runs out.

          - `BetaManagedAgentsRetryStatusExhausted object`

            This turn is dead and the session returns to idle. Client may send a new prompt. User messages that the agent has not yet read stay queued for a later turn. If the session has `async_tools` enabled, it can stay `running` with no time limit. The client can send a new prompt before it goes idle, which can end open tool calls. It can also go idle with `requires_action` if a tool call still waits on the client.

          - `BetaManagedAgentsRetryStatusTerminal object`

            The session encountered a terminal error and will transition to `terminated` state.

      - `BetaManagedAgentsModelRequestFailedErrorObject object`

        A model request failed for a reason other than overload or rate-limiting.

        - `type: "model_request_failed_error"`

        - `message: string`

          Human-readable error description.

        - `retry_status: BetaManagedAgentsRetryStatusRetrying or BetaManagedAgentsRetryStatusExhausted or BetaManagedAgentsRetryStatusTerminal`

          What the client should do next.

          - `BetaManagedAgentsRetryStatusRetrying object`

            The server is retrying automatically. Client should wait; the same error type may fire again as retrying, then once as exhausted when the retry budget runs out.

          - `BetaManagedAgentsRetryStatusExhausted object`

            This turn is dead and the session returns to idle. Client may send a new prompt. User messages that the agent has not yet read stay queued for a later turn. If the session has `async_tools` enabled, it can stay `running` with no time limit. The client can send a new prompt before it goes idle, which can end open tool calls. It can also go idle with `requires_action` if a tool call still waits on the client.

          - `BetaManagedAgentsRetryStatusTerminal object`

            The session encountered a terminal error and will transition to `terminated` state.

      - `BetaManagedAgentsMCPConnectionFailedErrorObject object`

        Failed to connect to an MCP server.

        - `type: "mcp_connection_failed_error"`

        - `mcp_server_name: string`

          Name of the MCP server that failed to connect.

        - `message: string`

          Human-readable error description.

        - `retry_status: BetaManagedAgentsRetryStatusRetrying or BetaManagedAgentsRetryStatusExhausted or BetaManagedAgentsRetryStatusTerminal`

          What the client should do next.

          - `BetaManagedAgentsRetryStatusRetrying object`

            The server is retrying automatically. Client should wait; the same error type may fire again as retrying, then once as exhausted when the retry budget runs out.

          - `BetaManagedAgentsRetryStatusExhausted object`

            This turn is dead and the session returns to idle. Client may send a new prompt. User messages that the agent has not yet read stay queued for a later turn. If the session has `async_tools` enabled, it can stay `running` with no time limit. The client can send a new prompt before it goes idle, which can end open tool calls. It can also go idle with `requires_action` if a tool call still waits on the client.

          - `BetaManagedAgentsRetryStatusTerminal object`

            The session encountered a terminal error and will transition to `terminated` state.

      - `BetaManagedAgentsMCPAuthenticationFailedErrorObject object`

        Authentication to an MCP server failed.

        - `type: "mcp_authentication_failed_error"`

        - `mcp_server_name: string`

          Name of the MCP server that failed authentication.

        - `message: string`

          Human-readable error description.

        - `retry_status: BetaManagedAgentsRetryStatusRetrying or BetaManagedAgentsRetryStatusExhausted or BetaManagedAgentsRetryStatusTerminal`

          What the client should do next.

          - `BetaManagedAgentsRetryStatusRetrying object`

            The server is retrying automatically. Client should wait; the same error type may fire again as retrying, then once as exhausted when the retry budget runs out.

          - `BetaManagedAgentsRetryStatusExhausted object`

            This turn is dead and the session returns to idle. Client may send a new prompt. User messages that the agent has not yet read stay queued for a later turn. If the session has `async_tools` enabled, it can stay `running` with no time limit. The client can send a new prompt before it goes idle, which can end open tool calls. It can also go idle with `requires_action` if a tool call still waits on the client.

          - `BetaManagedAgentsRetryStatusTerminal object`

            The session encountered a terminal error and will transition to `terminated` state.

      - `BetaManagedAgentsBillingErrorObject object`

        The caller's organization or workspace cannot make model requests — out of credits or spend limit reached. Retrying with the same credentials will not succeed; the caller must resolve the billing state.

        - `type: "billing_error"`

        - `message: string`

          Human-readable error description.

        - `retry_status: BetaManagedAgentsRetryStatusRetrying or BetaManagedAgentsRetryStatusExhausted or BetaManagedAgentsRetryStatusTerminal`

          What the client should do next.

          - `BetaManagedAgentsRetryStatusRetrying object`

            The server is retrying automatically. Client should wait; the same error type may fire again as retrying, then once as exhausted when the retry budget runs out.

          - `BetaManagedAgentsRetryStatusExhausted object`

            This turn is dead and the session returns to idle. Client may send a new prompt. User messages that the agent has not yet read stay queued for a later turn. If the session has `async_tools` enabled, it can stay `running` with no time limit. The client can send a new prompt before it goes idle, which can end open tool calls. It can also go idle with `requires_action` if a tool call still waits on the client.

          - `BetaManagedAgentsRetryStatusTerminal object`

            The session encountered a terminal error and will transition to `terminated` state.

      - `BetaManagedAgentsCredentialHostUnreachableErrorObject object`

        An `environment_variable` credential's `auth.networking.allowed_hosts` includes a host the environment's network policy does not permit.

        - `type: "credential_host_unreachable_error"`

        - `credential_id: string`

          ID of the affected credential.

        - `message: string`

          Human-readable error description.

        - `retry_status: BetaManagedAgentsRetryStatusRetrying or BetaManagedAgentsRetryStatusExhausted or BetaManagedAgentsRetryStatusTerminal`

          What the client should do next.

          - `BetaManagedAgentsRetryStatusRetrying object`

            The server is retrying automatically. Client should wait; the same error type may fire again as retrying, then once as exhausted when the retry budget runs out.

          - `BetaManagedAgentsRetryStatusExhausted object`

            This turn is dead and the session returns to idle. Client may send a new prompt. User messages that the agent has not yet read stay queued for a later turn. If the session has `async_tools` enabled, it can stay `running` with no time limit. The client can send a new prompt before it goes idle, which can end open tool calls. It can also go idle with `requires_action` if a tool call still waits on the client.

          - `BetaManagedAgentsRetryStatusTerminal object`

            The session encountered a terminal error and will transition to `terminated` state.

        - `vault_id: string`

          ID of the vault containing the affected credential.

      - `BetaManagedAgentsToolUseLimitReachedErrorObject object`

        The turn stopped at one of two limits on tool use, not because a request failed. One limit is on tool-use rounds (one model response that calls tools, plus running those tools, is one round). The other is on model responses in a row that each request a single tool call and are cut off by the model's output or context limit before the call is complete. None of those calls runs. `message` states the limit that applied. The thread goes idle with `stop_reason: retries_exhausted` (a child thread then terminates); the next `user.message` starts a new turn. If the session has `async_tools` enabled, the thread can stay `running` first. It can also go idle with `requires_action`, without terminating, if a tool call still waits on the client.

        - `type: "tool_use_limit_reached_error"`

        - `message: string`

          Human-readable error description.

        - `retry_status: BetaManagedAgentsRetryStatusRetrying or BetaManagedAgentsRetryStatusExhausted or BetaManagedAgentsRetryStatusTerminal`

          What the client should do next.

          - `BetaManagedAgentsRetryStatusRetrying object`

            The server is retrying automatically. Client should wait; the same error type may fire again as retrying, then once as exhausted when the retry budget runs out.

          - `BetaManagedAgentsRetryStatusExhausted object`

            This turn is dead and the session returns to idle. Client may send a new prompt. User messages that the agent has not yet read stay queued for a later turn. If the session has `async_tools` enabled, it can stay `running` with no time limit. The client can send a new prompt before it goes idle, which can end open tool calls. It can also go idle with `requires_action` if a tool call still waits on the client.

          - `BetaManagedAgentsRetryStatusTerminal object`

            The session encountered a terminal error and will transition to `terminated` state.

      - `BetaManagedAgentsCompactionLimitReachedErrorObject object`

        The turn stopped because the context was compacted the maximum number of times in a row without the model producing a message or a tool call, not because a request failed. The thread goes idle with `stop_reason: retries_exhausted` (a child thread then terminates); the next `user.message` starts a new turn. If the session has `async_tools` enabled, the thread can stay `running` first. It can also go idle with `requires_action`, without terminating, if a tool call still waits on the client.

        - `type: "compaction_limit_reached_error"`

        - `message: string`

          Human-readable error description.

        - `retry_status: BetaManagedAgentsRetryStatusRetrying or BetaManagedAgentsRetryStatusExhausted or BetaManagedAgentsRetryStatusTerminal`

          What the client should do next.

          - `BetaManagedAgentsRetryStatusRetrying object`

            The server is retrying automatically. Client should wait; the same error type may fire again as retrying, then once as exhausted when the retry budget runs out.

          - `BetaManagedAgentsRetryStatusExhausted object`

            This turn is dead and the session returns to idle. Client may send a new prompt. User messages that the agent has not yet read stay queued for a later turn. If the session has `async_tools` enabled, it can stay `running` with no time limit. The client can send a new prompt before it goes idle, which can end open tool calls. It can also go idle with `requires_action` if a tool call still waits on the client.

          - `BetaManagedAgentsRetryStatusTerminal object`

            The session encountered a terminal error and will transition to `terminated` state.

      - `BetaManagedAgentsRepositoryAuthenticationErrorObject object`

        The repository host rejected the credentials, or required credentials and received none.

        - `type: "repository_authentication_error"`

        - `message: string`

          Human-readable error description.

        - `repository_url: string or null`

          URL of the repository that could not be cloned. Null when it could not be identified.

        - `retry_status: BetaManagedAgentsRetryStatusRetrying or BetaManagedAgentsRetryStatusExhausted or BetaManagedAgentsRetryStatusTerminal`

          What the client should do next. Always `retrying`: the session keeps running without the repository.

          - `BetaManagedAgentsRetryStatusRetrying object`

            The server is retrying automatically. Client should wait; the same error type may fire again as retrying, then once as exhausted when the retry budget runs out.

          - `BetaManagedAgentsRetryStatusExhausted object`

            This turn is dead and the session returns to idle. Client may send a new prompt. User messages that the agent has not yet read stay queued for a later turn. If the session has `async_tools` enabled, it can stay `running` with no time limit. The client can send a new prompt before it goes idle, which can end open tool calls. It can also go idle with `requires_action` if a tool call still waits on the client.

          - `BetaManagedAgentsRetryStatusTerminal object`

            The session encountered a terminal error and will transition to `terminated` state.

      - `BetaManagedAgentsRepositoryForbiddenErrorObject object`

        The repository host refused access to the repository.

        - `type: "repository_forbidden_error"`

        - `message: string`

          Human-readable error description.

        - `repository_url: string or null`

          URL of the repository that could not be cloned. Null when it could not be identified.

        - `retry_status: BetaManagedAgentsRetryStatusRetrying or BetaManagedAgentsRetryStatusExhausted or BetaManagedAgentsRetryStatusTerminal`

          What the client should do next. Always `retrying`: the session keeps running without the repository.

          - `BetaManagedAgentsRetryStatusRetrying object`

            The server is retrying automatically. Client should wait; the same error type may fire again as retrying, then once as exhausted when the retry budget runs out.

          - `BetaManagedAgentsRetryStatusExhausted object`

            This turn is dead and the session returns to idle. Client may send a new prompt. User messages that the agent has not yet read stay queued for a later turn. If the session has `async_tools` enabled, it can stay `running` with no time limit. The client can send a new prompt before it goes idle, which can end open tool calls. It can also go idle with `requires_action` if a tool call still waits on the client.

          - `BetaManagedAgentsRetryStatusTerminal object`

            The session encountered a terminal error and will transition to `terminated` state.

      - `BetaManagedAgentsRepositoryNotFoundErrorObject object`

        The repository host reported the repository as not found.

        - `type: "repository_not_found_error"`

        - `message: string`

          Human-readable error description.

        - `repository_url: string or null`

          URL of the repository that could not be cloned. Null when it could not be identified.

        - `retry_status: BetaManagedAgentsRetryStatusRetrying or BetaManagedAgentsRetryStatusExhausted or BetaManagedAgentsRetryStatusTerminal`

          What the client should do next. Always `retrying`: the session keeps running without the repository.

          - `BetaManagedAgentsRetryStatusRetrying object`

            The server is retrying automatically. Client should wait; the same error type may fire again as retrying, then once as exhausted when the retry budget runs out.

          - `BetaManagedAgentsRetryStatusExhausted object`

            This turn is dead and the session returns to idle. Client may send a new prompt. User messages that the agent has not yet read stay queued for a later turn. If the session has `async_tools` enabled, it can stay `running` with no time limit. The client can send a new prompt before it goes idle, which can end open tool calls. It can also go idle with `requires_action` if a tool call still waits on the client.

          - `BetaManagedAgentsRetryStatusTerminal object`

            The session encountered a terminal error and will transition to `terminated` state.

      - `BetaManagedAgentsRepositoryCheckoutErrorObject object`

        The requested branch or commit does not exist in the repository.

        - `type: "repository_checkout_error"`

        - `message: string`

          Human-readable error description.

        - `repository_url: string or null`

          URL of the repository that could not be cloned. Null when it could not be identified.

        - `retry_status: BetaManagedAgentsRetryStatusRetrying or BetaManagedAgentsRetryStatusExhausted or BetaManagedAgentsRetryStatusTerminal`

          What the client should do next. Always `retrying`: the session keeps running without the repository.

          - `BetaManagedAgentsRetryStatusRetrying object`

            The server is retrying automatically. Client should wait; the same error type may fire again as retrying, then once as exhausted when the retry budget runs out.

          - `BetaManagedAgentsRetryStatusExhausted object`

            This turn is dead and the session returns to idle. Client may send a new prompt. User messages that the agent has not yet read stay queued for a later turn. If the session has `async_tools` enabled, it can stay `running` with no time limit. The client can send a new prompt before it goes idle, which can end open tool calls. It can also go idle with `requires_action` if a tool call still waits on the client.

          - `BetaManagedAgentsRetryStatusTerminal object`

            The session encountered a terminal error and will transition to `terminated` state.

      - `BetaManagedAgentsRepositoryCloneErrorObject object`

        The repository could not be cloned.

        - `type: "repository_clone_error"`

        - `message: string`

          Human-readable error description.

        - `repository_url: string or null`

          URL of the repository that could not be cloned. Null when it could not be identified.

        - `retry_status: BetaManagedAgentsRetryStatusRetrying or BetaManagedAgentsRetryStatusExhausted or BetaManagedAgentsRetryStatusTerminal`

          What the client should do next. Always `retrying`: the session keeps running without the repository.

          - `BetaManagedAgentsRetryStatusRetrying object`

            The server is retrying automatically. Client should wait; the same error type may fire again as retrying, then once as exhausted when the retry budget runs out.

          - `BetaManagedAgentsRetryStatusExhausted object`

            This turn is dead and the session returns to idle. Client may send a new prompt. User messages that the agent has not yet read stay queued for a later turn. If the session has `async_tools` enabled, it can stay `running` with no time limit. The client can send a new prompt before it goes idle, which can end open tool calls. It can also go idle with `requires_action` if a tool call still waits on the client.

          - `BetaManagedAgentsRetryStatusTerminal object`

            The session encountered a terminal error and will transition to `terminated` state.

      - `BetaManagedAgentsMediaDownloadFailedErrorObject object`

        The agent went on without an image or document, because its URL could not be downloaded.

        - `type: "media_download_failed_error"`

        - `content_index: number or null`

          The block's zero-based position in that event's `content`. Null when the position is not known.

          format: int32

        - `event_id: string or null`

          The `id` of the event whose `content` holds the block. Null when the event is not known.

        - `message: string`

          Human-readable error description.

        - `retry_status: BetaManagedAgentsRetryStatusRetrying or BetaManagedAgentsRetryStatusExhausted or BetaManagedAgentsRetryStatusTerminal`

          What the client should do next. Always `retrying`: the session keeps running without the content block.

          - `BetaManagedAgentsRetryStatusRetrying object`

            The server is retrying automatically. Client should wait; the same error type may fire again as retrying, then once as exhausted when the retry budget runs out.

          - `BetaManagedAgentsRetryStatusExhausted object`

            This turn is dead and the session returns to idle. Client may send a new prompt. User messages that the agent has not yet read stay queued for a later turn. If the session has `async_tools` enabled, it can stay `running` with no time limit. The client can send a new prompt before it goes idle, which can end open tool calls. It can also go idle with `requires_action` if a tool call still waits on the client.

          - `BetaManagedAgentsRetryStatusTerminal object`

            The session encountered a terminal error and will transition to `terminated` state.

      - `BetaManagedAgentsMediaProcessingFailedErrorObject object`

        The agent went on without an image or document, because its content could not be read.

        - `type: "media_processing_failed_error"`

        - `content_index: number or null`

          The block's zero-based position in that event's `content`. Null when the position is not known.

          format: int32

        - `event_id: string or null`

          The `id` of the event whose `content` holds the block. Null when the event is not known.

        - `message: string`

          Human-readable error description.

        - `retry_status: BetaManagedAgentsRetryStatusRetrying or BetaManagedAgentsRetryStatusExhausted or BetaManagedAgentsRetryStatusTerminal`

          What the client should do next. Always `retrying`: the session keeps running without the content block.

          - `BetaManagedAgentsRetryStatusRetrying object`

            The server is retrying automatically. Client should wait; the same error type may fire again as retrying, then once as exhausted when the retry budget runs out.

          - `BetaManagedAgentsRetryStatusExhausted object`

            This turn is dead and the session returns to idle. Client may send a new prompt. User messages that the agent has not yet read stay queued for a later turn. If the session has `async_tools` enabled, it can stay `running` with no time limit. The client can send a new prompt before it goes idle, which can end open tool calls. It can also go idle with `requires_action` if a tool call still waits on the client.

          - `BetaManagedAgentsRetryStatusTerminal object`

            The session encountered a terminal error and will transition to `terminated` state.

      - `BetaManagedAgentsImageDimensionsTooLargeErrorObject object`

        The agent went on without an image, because its width or height is over the limit. The limit is lower on a model request with many images.

        - `type: "image_dimensions_too_large_error"`

        - `content_index: number or null`

          The block's zero-based position in that event's `content`. Null when the position is not known.

          format: int32

        - `event_id: string or null`

          The `id` of the event whose `content` holds the block. Null when the event is not known.

        - `message: string`

          Human-readable error description.

        - `retry_status: BetaManagedAgentsRetryStatusRetrying or BetaManagedAgentsRetryStatusExhausted or BetaManagedAgentsRetryStatusTerminal`

          What the client should do next. Always `retrying`: the session keeps running without the content block.

          - `BetaManagedAgentsRetryStatusRetrying object`

            The server is retrying automatically. Client should wait; the same error type may fire again as retrying, then once as exhausted when the retry budget runs out.

          - `BetaManagedAgentsRetryStatusExhausted object`

            This turn is dead and the session returns to idle. Client may send a new prompt. User messages that the agent has not yet read stay queued for a later turn. If the session has `async_tools` enabled, it can stay `running` with no time limit. The client can send a new prompt before it goes idle, which can end open tool calls. It can also go idle with `requires_action` if a tool call still waits on the client.

          - `BetaManagedAgentsRetryStatusTerminal object`

            The session encountered a terminal error and will transition to `terminated` state.

      - `BetaManagedAgentsFileNotFoundErrorObject object`

        The agent went on without an image or document, because its File no longer exists or the session cannot access it.

        - `type: "file_not_found_error"`

        - `content_index: number or null`

          The block's zero-based position in that event's `content`. Null when the position is not known.

          format: int32

        - `event_id: string or null`

          The `id` of the event whose `content` holds the block. Null when the event is not known.

        - `message: string`

          Human-readable error description.

        - `retry_status: BetaManagedAgentsRetryStatusRetrying or BetaManagedAgentsRetryStatusExhausted or BetaManagedAgentsRetryStatusTerminal`

          What the client should do next. Always `retrying`: the session keeps running without the content block.

          - `BetaManagedAgentsRetryStatusRetrying object`

            The server is retrying automatically. Client should wait; the same error type may fire again as retrying, then once as exhausted when the retry budget runs out.

          - `BetaManagedAgentsRetryStatusExhausted object`

            This turn is dead and the session returns to idle. Client may send a new prompt. User messages that the agent has not yet read stay queued for a later turn. If the session has `async_tools` enabled, it can stay `running` with no time limit. The client can send a new prompt before it goes idle, which can end open tool calls. It can also go idle with `requires_action` if a tool call still waits on the client.

          - `BetaManagedAgentsRetryStatusTerminal object`

            The session encountered a terminal error and will transition to `terminated` state.

      - `BetaManagedAgentsMediaRejectedErrorObject object`

        The agent went on without an image or document, because a model request was rejected for a cause that has no type of its own. The image or document may be fine.

        - `type: "media_rejected_error"`

        - `content_index: number or null`

          The block's zero-based position in that event's `content`. Null when the position is not known.

          format: int32

        - `event_id: string or null`

          The `id` of the event whose `content` holds the block. Null when the event is not known.

        - `message: string`

          Human-readable error description.

        - `retry_status: BetaManagedAgentsRetryStatusRetrying or BetaManagedAgentsRetryStatusExhausted or BetaManagedAgentsRetryStatusTerminal`

          What the client should do next. Always `retrying`: the session keeps running without the content block.

          - `BetaManagedAgentsRetryStatusRetrying object`

            The server is retrying automatically. Client should wait; the same error type may fire again as retrying, then once as exhausted when the retry budget runs out.

          - `BetaManagedAgentsRetryStatusExhausted object`

            This turn is dead and the session returns to idle. Client may send a new prompt. User messages that the agent has not yet read stay queued for a later turn. If the session has `async_tools` enabled, it can stay `running` with no time limit. The client can send a new prompt before it goes idle, which can end open tool calls. It can also go idle with `requires_action` if a tool call still waits on the client.

          - `BetaManagedAgentsRetryStatusTerminal object`

            The session encountered a terminal error and will transition to `terminated` state.

    - `processed_at: string`

      Timestamp when the error occurred.

      format: date-time

  - `BetaManagedAgentsSessionStatusRescheduledEvent object`

    Indicates the session is recovering from an error state and is rescheduled for execution.

    - `type: "session.status_rescheduled"`

    - `id: string`

      Unique identifier for this event.

    - `processed_at: string`

      Timestamp of status change.

      format: date-time

  - `BetaManagedAgentsSessionStatusRunningEvent object`

    Indicates the session is actively running and the agent is working.

    - `type: "session.status_running"`

    - `id: string`

      Unique identifier for this event.

    - `processed_at: string`

      Timestamp of status change.

      format: date-time

  - `BetaManagedAgentsSessionStatusIdleEvent object`

    Indicates the agent has paused and is awaiting user input.

    - `type: "session.status_idle"`

    - `id: string`

      Unique identifier for this event.

    - `processed_at: string`

      Timestamp of status change.

      format: date-time

    - `stop_details: BetaManagedAgentsSessionRefusalStopDetails or null`

      Structured information about why the session stopped. `null` when there is nothing more to report.

      - `type: "refusal"`

      - `category: "cyber" or "bio" or "frontier_llm" or 3 more or null`

        The policy category that triggered the refusal, or `null` when there is no named category. New values can be added over time.

        - `"cyber"`

        - `"bio"`

        - `"frontier_llm"`

        - `"reasoning_extraction"`

        - `"general_harms"`

        - `"cryptanalysis"`

      - `explanation: string or null`

        Human-readable explanation of the refusal, or `null` when none is available. The wording can change, so do not parse it.

    - `stop_reason: BetaManagedAgentsSessionEndTurn or BetaManagedAgentsSessionRequiresAction or BetaManagedAgentsSessionRetriesExhausted or 2 more`

      - `BetaManagedAgentsSessionEndTurn object`

        The agent completed its turn naturally and is ready for the next user message.

        - `type: "end_turn"`

      - `BetaManagedAgentsSessionRequiresAction object`

        The agent is idle waiting on one or more blocking user-input events (tool confirmation, custom tool result, etc.). Resolving all of them transitions the session back to running. If the session has `async_tools` enabled, it can also go back to running after some of them are resolved, after an accepted `user.message`, or with no input from the client.

        - `type: "requires_action"`

        - `event_ids: array of string`

          The ids of events the agent is blocked on. Resolving fewer than all re-emits `session.status_idle` with the remainder. If the session has `async_tools` enabled, it can go to `running` first, and the next idle event can list other ids. Several idle events can list the same id, so execute each call only once.

      - `BetaManagedAgentsSessionRetriesExhausted object`

        The turn ended because repeated errors exhausted the retry budget or an error escalated to `retry_status: 'exhausted'`.

        - `type: "retries_exhausted"`

      - `BetaManagedAgentsSessionBudgetReached object`

        The agent stopped because the session's tracked list cost reached its budget, or because its usage includes a model with no list price (which the budget cannot measure). Raise the budget to continue — or, if raising is rejected because a model has no list price, remove the budget.

        - `type: "budget_reached"`

      - `BetaManagedAgentsSessionRefusal object`

        The turn ended because the model's response was refused, for example by a safety classifier.

        - `type: "refusal"`

  - `BetaManagedAgentsSessionStatusTerminatedEvent object`

    Indicates the session has terminated, either due to an error or completion.

    - `type: "session.status_terminated"`

    - `id: string`

      Unique identifier for this event.

    - `processed_at: string`

      Timestamp of status change.

      format: date-time

  - `BetaManagedAgentsSessionThreadCreatedEvent object`

    Emitted when a child thread is created. Written to the parent thread's output stream so clients observing the session see child creation.

    - `type: "session.thread_created"`

    - `id: string`

      Unique identifier for this event.

    - `agent_name: string`

      Name of the callable agent the thread runs.

    - `processed_at: string`

      Timestamp when the thread was created.

      format: date-time

    - `session_thread_id: string`

      Public `sthr_` ID of the newly created thread.

    - `workflow_run_id: string or null`

      Identifier of the workflow run that created the thread, or `null` for any other thread.

  - `BetaManagedAgentsSpanOutcomeEvaluationStartEvent object`

    Emitted when an outcome evaluation cycle begins.

    - `type: "span.outcome_evaluation_start"`

    - `id: string`

      Unique identifier for this event.

    - `iteration: number`

      0-indexed revision cycle. 0 is the first evaluation; 1 is the re-evaluation after the first revision; etc.

      format: int32

    - `outcome_id: string`

      The `outc_` ID of the outcome being evaluated.

    - `processed_at: string`

      Timestamp when outcome evaluation started.

      format: date-time

  - `BetaManagedAgentsSpanOutcomeEvaluationEndEvent object`

    Emitted when an outcome evaluation cycle completes. Carries the verdict and aggregate token usage. A verdict of `needs_revision` means another evaluation cycle follows; `satisfied`, `max_iterations_reached`, `failed`, or `interrupted` are terminal — no further evaluation cycles follow.

    - `type: "span.outcome_evaluation_end"`

    - `id: string`

      Unique identifier for this event.

    - `explanation: string`

      Human-readable explanation of the verdict. For `needs_revision`, describes which criteria failed and why.

    - `iteration: number`

      0-indexed revision cycle, matching the corresponding `span.outcome_evaluation_start`.

      format: int32

    - `outcome_evaluation_start_id: string`

      The id of the corresponding `span.outcome_evaluation_start` event.

    - `outcome_id: string`

      The `outc_` ID of the outcome being evaluated.

    - `processed_at: string`

      Timestamp when outcome evaluation ended.

      format: date-time

    - `result: string`

      Evaluation verdict. 'satisfied': criteria met, session goes idle. 'needs_revision': criteria not met, another revision cycle follows. 'max_iterations_reached': evaluation budget exhausted with criteria still unmet — one final acknowledgment turn follows before the session goes idle, but no further evaluation runs. 'failed': grader determined the rubric does not apply to the deliverables. 'interrupted': user sent an interrupt while evaluation was in progress.

    - `usage: BetaManagedAgentsSpanModelUsage`

      Aggregate token usage for this evaluation cycle. Sums across all grader model requests within the cycle.

      - `cache_creation_input_tokens: number`

        Tokens used to create prompt cache in this request.

        format: int32

      - `cache_read_input_tokens: number`

        Tokens read from prompt cache in this request.

        format: int32

      - `input_tokens: number`

        Input tokens consumed by this request.

        format: int32

      - `output_tokens: number`

        Output tokens generated by this request.

        format: int32

      - `speed: optional "standard" or "fast" or null`

        Inference speed tier this request actually ran at. Mirrors `usage.speed` on /v1/messages. Only present when the fast-mode beta is active.

        - `"standard"`

        - `"fast"`

  - `BetaManagedAgentsSpanModelRequestStartEvent object`

    Emitted when a model request is initiated by the agent.

    - `type: "span.model_request_start"`

    - `id: string`

      Unique identifier for this event.

    - `processed_at: string`

      Timestamp when the model request started.

      format: date-time

  - `BetaManagedAgentsSpanModelRequestEndEvent object`

    Emitted when a model request completes.

    - `type: "span.model_request_end"`

    - `id: string`

      Unique identifier for this event.

    - `is_error: boolean or null`

      Whether the model request resulted in an error.

    - `model_request_start_id: string`

      The id of the corresponding `span.model_request_start` event.

    - `model_usage: BetaManagedAgentsSpanModelUsage`

      Token usage for this model request.

    - `processed_at: string`

      Timestamp when the model request completed.

      format: date-time

  - `BetaManagedAgentsSpanOutcomeEvaluationOngoingEvent object`

    Periodic heartbeat emitted while an outcome evaluation cycle is in progress. Distinguishes 'evaluation is actively running' from 'evaluation is stuck' between the corresponding `span.outcome_evaluation_start` and `span.outcome_evaluation_end` events.

    - `type: "span.outcome_evaluation_ongoing"`

    - `id: string`

      Unique identifier for this event.

    - `iteration: number`

      0-indexed revision cycle, matching the corresponding `span.outcome_evaluation_start`.

      format: int32

    - `outcome_id: string`

      The `outc_` ID of the outcome being evaluated.

    - `processed_at: string`

      Timestamp when this heartbeat was emitted.

      format: date-time

  - `BetaManagedAgentsUserDefineOutcomeEvent object`

    Echo of a `user.define_outcome` input event. Carries the server-generated `outcome_id` that subsequent `span.outcome_evaluation_*` events reference.

    - `type: "user.define_outcome"`

    - `id: string`

      Unique identifier for this event.

    - `description: string`

      What the agent should produce. Copied from the input event.

    - `max_iterations: number or null`

      Evaluate-then-revise cycles before giving up. Default 3, max 20.

      format: int32

    - `outcome_id: string`

      Server-generated `outc_` ID for this outcome. Referenced by `span.outcome_evaluation_*` events and the session's `outcome_evaluations` list.

    - `processed_at: string`

      Timestamp when the outcome was accepted.

      format: date-time

    - `rubric: BetaManagedAgentsFileRubric or BetaManagedAgentsTextRubric`

      How to grade the outcome. File rubrics are currently resolved to their text content; clients should handle both variants.

      - `BetaManagedAgentsFileRubric object`

        Rubric referenced by a file uploaded via the Files API.

        - `type: "file"`

        - `file_id: string`

          ID of the rubric file.

      - `BetaManagedAgentsTextRubric object`

        Rubric content provided inline as text.

        - `type: "text"`

        - `content: string`

          Rubric content. Plain text or markdown — the grader treats it as freeform text.

  - `BetaManagedAgentsSessionDeletedEvent object`

    Emitted when a session has been deleted. Terminates any active event stream — no further events will be emitted for this session.

    - `type: "session.deleted"`

    - `id: string`

      Unique identifier for this event.

    - `processed_at: string`

      Timestamp when the session was deleted.

      format: date-time

  - `BetaManagedAgentsSessionThreadStatusRunningEvent object`

    A session thread has begun executing. Emitted on the thread's own stream and cross-posted to the primary stream for child threads.

    - `type: "session.thread_status_running"`

    - `id: string`

      Unique identifier for this event.

    - `agent_name: string`

      Name of the agent the thread runs.

    - `processed_at: string`

      Timestamp of the status transition.

      format: date-time

    - `session_thread_id: string`

      Public sthr_ ID of the thread that started running.

  - `BetaManagedAgentsSessionThreadStatusIdleEvent object`

    A session thread has yielded and is awaiting input. Emitted on the thread's own stream and cross-posted to the primary stream for child threads.

    - `type: "session.thread_status_idle"`

    - `id: string`

      Unique identifier for this event.

    - `agent_name: string`

      Name of the agent the thread runs.

    - `processed_at: string`

      Timestamp of the status transition.

      format: date-time

    - `session_thread_id: string`

      Public sthr_ ID of the thread that went idle.

    - `stop_details: BetaManagedAgentsSessionRefusalStopDetails or null`

      Structured information about why the thread stopped. `null` when there is nothing more to report.

    - `stop_reason: BetaManagedAgentsSessionEndTurn or BetaManagedAgentsSessionRequiresAction or BetaManagedAgentsSessionRetriesExhausted or 2 more`

      - `BetaManagedAgentsSessionEndTurn object`

        The agent completed its turn naturally and is ready for the next user message.

      - `BetaManagedAgentsSessionRequiresAction object`

        The agent is idle waiting on one or more blocking user-input events (tool confirmation, custom tool result, etc.). Resolving all of them transitions the session back to running. If the session has `async_tools` enabled, it can also go back to running after some of them are resolved, after an accepted `user.message`, or with no input from the client.

      - `BetaManagedAgentsSessionRetriesExhausted object`

        The turn ended because repeated errors exhausted the retry budget or an error escalated to `retry_status: 'exhausted'`.

      - `BetaManagedAgentsSessionBudgetReached object`

        The agent stopped because the session's tracked list cost reached its budget, or because its usage includes a model with no list price (which the budget cannot measure). Raise the budget to continue — or, if raising is rejected because a model has no list price, remove the budget.

      - `BetaManagedAgentsSessionRefusal object`

        The turn ended because the model's response was refused, for example by a safety classifier.

  - `BetaManagedAgentsSessionThreadStatusTerminatedEvent object`

    A session thread has terminated and will accept no further input. Emitted on the thread's own stream and cross-posted to the primary stream for child threads.

    - `type: "session.thread_status_terminated"`

    - `id: string`

      Unique identifier for this event.

    - `agent_name: string`

      Name of the agent the thread runs.

    - `processed_at: string`

      Timestamp of the status transition.

      format: date-time

    - `session_thread_id: string`

      Public sthr_ ID of the thread that terminated.

  - `BetaManagedAgentsUserToolResultEvent object`

    Event sent by the client providing the result of an agent-toolset tool execution. Only valid on `self_hosted` environments, where sandbox-routed tools are executed by the client rather than the server.

    - `type: "user.tool_result"`

    - `id: string`

      Unique identifier for this event.

    - `tool_use_id: string`

      The id of the `agent.tool_use` event this result corresponds to, which can be found in the last `session.status_idle` [event's](https://platform.claude.com/docs/en/api/beta/sessions/events/list?sdk=http#beta_managed_agents_session_requires_action.event_ids) `stop_reason.event_ids` field. If the session has `async_tools` enabled, the session may never enter the idle state, so watch for `agent.tool_use` events and not session status. Run a call only if its `evaluated_permission` is `allow`, or after a `user.tool_confirmation` allows it.

    - `content: optional array of BetaManagedAgentsTextBlock or BetaManagedAgentsImageBlock or BetaManagedAgentsDocumentBlock or BetaManagedAgentsSearchResultBlock`

      The result content returned by the tool.

      - `BetaManagedAgentsTextBlock object`

        Regular text content.

      - `BetaManagedAgentsImageBlock object`

        Image content specified directly as base64 data or as a reference via a URL.

      - `BetaManagedAgentsDocumentBlock object`

        Document content, either specified directly as base64 data, as text, or as a reference via a URL.

      - `BetaManagedAgentsSearchResultBlock object`

        A block containing a web search result.

    - `is_error: optional boolean or null`

      Whether the tool execution resulted in an error.

    - `processed_at: optional string or null`

      Timestamp when this result was processed.

      format: date-time

    - `session_thread_id: optional string or null`

      Set by the server to the subagent thread this result was routed to. Omitted when it was routed to the primary thread.

  - `BetaManagedAgentsSessionThreadStatusRescheduledEvent object`

    A session thread hit a transient error and is retrying automatically. Emitted on the thread's own stream and cross-posted to the primary stream for child threads.

    - `type: "session.thread_status_rescheduled"`

    - `id: string`

      Unique identifier for this event.

    - `agent_name: string`

      Name of the agent the thread runs.

    - `processed_at: string`

      Timestamp of the status transition.

      format: date-time

    - `session_thread_id: string`

      Public sthr_ ID of the thread that is retrying.

  - `BetaManagedAgentsSessionUpdatedEvent object`

    Emitted when an UpdateSession request changed at least one field. Carries only the fields that changed; absent fields were not part of the update. The new configuration applies from the next turn.

    - `type: "session.updated"`

    - `id: string`

      Unique identifier for this event.

    - `processed_at: string`

      Timestamp when the update was applied.

      format: date-time

    - `agent: optional BetaManagedAgentsSessionAgent or null`

      The session's effective agent configuration after the update. Present only when the update changed `agent` (tools or mcp_servers); when present it is the full materialised snapshot, not a diff.

      - `type: "agent"`

      - `id: string`

      - `description: string or null`

      - `execution_identity: BetaManagedAgentsExecutionIdentity`

        Execution principal snapshotted from the agent at session creation. Always present; `{"type": "service_account"}` when runs carry no customer-named principal.

        - `BetaManagedAgentsAWSRoleExecutionIdentity object`

          An AWS IAM role principal as returned in API responses.

          - `type: "aws_role"`

          - `role_arn: string`

            The IAM role's ARN.

        - `BetaManagedAgentsServiceAccountExecutionIdentity object`

          The Anthropic-managed service account as returned in API responses.

          - `type: "service_account"`

      - `mcp_servers: array of BetaManagedAgentsMCPServerURLDefinition`

        - `type: "url"`

        - `name: string`

        - `url: string`

      - `model: BetaManagedAgentsModelConfig`

        Model identifier and configuration.

        - `id: BetaManagedAgentsModel`

          The model that will power your agent.

          See [models](https://docs.anthropic.com/en/docs/models-overview) for additional details and options.

          - `"claude-opus-5-6"`

            Powerful intelligence for coding, knowledge work, and long-running agents

          - `"claude-sonnet-5-6"`

            Efficient model for coding and agents

          - `"claude-fable-5-2"`

            Built for the most ambitious work in coding, enterprise workflows, and the sciences

          - `"claude-haiku-5-5"`

            Fastest model for high-volume, real-time tasks

          - `"claude-sonnet-5-5"`

            Efficient model for coding and agents

          - `"claude-opus-5-5"`

            Powerful intelligence for coding, knowledge work, and long-running agents

          - `"claude-fable-5-1"`

            Frontier intelligence for ambitious tasks across coding, scientific discovery, and enterprise workflows

          - `"claude-sonnet-5"`

            Efficient model for coding and agents

          - `"claude-fable-5"`

            Next generation of intelligence for the hardest knowledge work and coding problems

          - `"claude-opus-5"`

            Powerful intelligence for long-running agents and coding

          - `"claude-opus-4-8"`

            Powerful intelligence for long-running agents and coding

          - `"claude-opus-4-7"`

            Powerful intelligence for long-running agents and coding

          - `"claude-opus-4-6"`

            Powerful intelligence for long-running agents and coding

          - `"claude-sonnet-4-6"`

            Best combination of speed and intelligence

          - `"claude-haiku-4-5"`

          - `"claude-haiku-4-5-20251001"`

          - `"claude-opus-4-5"`

            **Deprecated**: Will reach end-of-life on January 22, 2027. Please migrate to claude-opus-5-5. Visit https://docs.anthropic.com/en/docs/resources/model-deprecations for more information.

            Powerful intelligence for long-running agents and coding

          - `"claude-opus-4-5-20251101"`

            **Deprecated**: Will reach end-of-life on January 22, 2027. Please migrate to claude-opus-5-5. Visit https://docs.anthropic.com/en/docs/resources/model-deprecations for more information.

            Powerful intelligence for long-running agents and coding

          - `string`

        - `effort: optional BetaManagedAgentsEffortLow or BetaManagedAgentsEffortMedium or BetaManagedAgentsEffortHigh or 2 more`

          How hard Claude works on each inference call. One of `low`, `medium`, `high`, `xhigh`, `max`. Always present; resolved to the per-model default at save time when not supplied.

          - `BetaManagedAgentsEffortLow object`

            Low effort. Favors latency over reasoning depth.

            - `type: "low"`

          - `BetaManagedAgentsEffortMedium object`

            Medium effort. Balances latency and reasoning depth.

            - `type: "medium"`

          - `BetaManagedAgentsEffortHigh object`

            High effort. Favors reasoning depth.

            - `type: "high"`

          - `BetaManagedAgentsEffortXHigh object`

            Extra-high effort. Not all models accept this level.

            - `type: "xhigh"`

          - `BetaManagedAgentsEffortMax object`

            Maximum effort. Favors reasoning depth over latency.

            - `type: "max"`

        - `inference_geo: optional string`

          Geographic region for model inference. When unset, requests fall through to the workspace's default_inference_geo.

        - `speed: optional "standard" or "fast"`

          Inference speed mode. `fast` provides significantly faster output token generation at premium pricing. Defaults to `standard`. Not all models support `fast`; invalid combinations are rejected at create time.

          - `"standard"`

          - `"fast"`

      - `multiagent: BetaManagedAgentsSessionMultiagent or null`

        Resolved multiagent orchestration configuration. Null when the agent is single-threaded.

        - `BetaManagedAgentsSessionMultiagentCoordinator object`

          Resolved coordinator topology with full agent definitions for each roster member.

          - `type: "coordinator"`

          - `agents: array of BetaManagedAgentsSessionThreadAgent or BetaManagedAgentsAdvisor`

            Full `agent` definitions the coordinator may spawn as session threads.

            - `BetaManagedAgentsSessionThreadAgent object`

              Resolved `agent` definition for a single `session_thread`. Snapshot of the agent at thread creation time. The multiagent roster is not repeated here; read it from `Session.agent`.

              - `type: "agent"`

              - `id: string`

              - `description: string or null`

              - `execution_identity: BetaManagedAgentsExecutionIdentity`

                Execution principal snapshotted from the agent at session creation. Always present; `{"type": "service_account"}` when runs carry no customer-named principal.

              - `mcp_servers: array of BetaManagedAgentsMCPServerURLDefinition`

                - `type: "url"`

                - `name: string`

                - `url: string`

              - `model: BetaManagedAgentsModelConfig`

                Model identifier and configuration.

              - `name: string`

              - `skills: array of BetaManagedAgentsAnthropicSkill or BetaManagedAgentsCustomSkill`

                - `BetaManagedAgentsAnthropicSkill object`

                  A resolved Anthropic-managed skill.

                  - `type: "anthropic"`

                  - `skill_id: string`

                  - `version: string`

                - `BetaManagedAgentsCustomSkill object`

                  A resolved user-created custom skill.

                  - `type: "custom"`

                  - `skill_id: string`

                  - `version: string`

              - `system: string or null`

              - `tools: array of BetaManagedAgentsAgentToolset20260401 or BetaManagedAgentsMCPToolset or BetaManagedAgentsCustomTool`

                - `BetaManagedAgentsAgentToolset20260401 object`

                  - `type: "agent_toolset_20260401"`

                  - `configs: array of BetaManagedAgentsAgentToolConfig`

                    - `BetaManagedAgentsBashToolConfig object`

                      Configuration for the bash tool.

                      - `type: "bash"`

                      - `enabled: boolean`

                      - `name: "bash"`

                      - `permission_policy: BetaManagedAgentsAlwaysAllowPolicy or BetaManagedAgentsAlwaysAskPolicy or BetaManagedAgentsAutoPolicy`

                        Permission policy for tool execution.

                        - `BetaManagedAgentsAlwaysAllowPolicy object`

                          Tool calls are automatically approved without user confirmation.

                          - `type: "always_allow"`

                        - `BetaManagedAgentsAlwaysAskPolicy object`

                          Tool calls require user confirmation before execution.

                          - `type: "always_ask"`

                        - `BetaManagedAgentsAutoPolicy object`

                          The server decides each tool call individually: it judges, from the tool, its input, and the session content so far, whether the call is safe to execute or high-risk, and evaluates it to allow when judged safe and to deny when judged high-risk. A call the server cannot reach a judgement on evaluates to ask, or for some causes to deny, for example when the organization is out of credits or has reached a spend limit.

                          - `type: "auto"`

                    - `BetaManagedAgentsEditToolConfig object`

                      Configuration for the edit tool.

                      - `type: "edit"`

                      - `enabled: boolean`

                      - `name: "edit"`

                      - `permission_policy: BetaManagedAgentsAlwaysAllowPolicy or BetaManagedAgentsAlwaysAskPolicy or BetaManagedAgentsAutoPolicy`

                        Permission policy for tool execution.

                        - `BetaManagedAgentsAlwaysAllowPolicy object`

                          Tool calls are automatically approved without user confirmation.

                        - `BetaManagedAgentsAlwaysAskPolicy object`

                          Tool calls require user confirmation before execution.

                        - `BetaManagedAgentsAutoPolicy object`

                          The server decides each tool call individually: it judges, from the tool, its input, and the session content so far, whether the call is safe to execute or high-risk, and evaluates it to allow when judged safe and to deny when judged high-risk. A call the server cannot reach a judgement on evaluates to ask, or for some causes to deny, for example when the organization is out of credits or has reached a spend limit.

                    - `BetaManagedAgentsReadToolConfig object`

                      Configuration for the read tool.

                      - `type: "read"`

                      - `enabled: boolean`

                      - `name: "read"`

                      - `permission_policy: BetaManagedAgentsAlwaysAllowPolicy or BetaManagedAgentsAlwaysAskPolicy or BetaManagedAgentsAutoPolicy`

                        Permission policy for tool execution.

                        - `BetaManagedAgentsAlwaysAllowPolicy object`

                          Tool calls are automatically approved without user confirmation.

                        - `BetaManagedAgentsAlwaysAskPolicy object`

                          Tool calls require user confirmation before execution.

                        - `BetaManagedAgentsAutoPolicy object`

                          The server decides each tool call individually: it judges, from the tool, its input, and the session content so far, whether the call is safe to execute or high-risk, and evaluates it to allow when judged safe and to deny when judged high-risk. A call the server cannot reach a judgement on evaluates to ask, or for some causes to deny, for example when the organization is out of credits or has reached a spend limit.

                    - `BetaManagedAgentsWriteToolConfig object`

                      Configuration for the write tool.

                      - `type: "write"`

                      - `enabled: boolean`

                      - `name: "write"`

                      - `permission_policy: BetaManagedAgentsAlwaysAllowPolicy or BetaManagedAgentsAlwaysAskPolicy or BetaManagedAgentsAutoPolicy`

                        Permission policy for tool execution.

                        - `BetaManagedAgentsAlwaysAllowPolicy object`

                          Tool calls are automatically approved without user confirmation.

                        - `BetaManagedAgentsAlwaysAskPolicy object`

                          Tool calls require user confirmation before execution.

                        - `BetaManagedAgentsAutoPolicy object`

                          The server decides each tool call individually: it judges, from the tool, its input, and the session content so far, whether the call is safe to execute or high-risk, and evaluates it to allow when judged safe and to deny when judged high-risk. A call the server cannot reach a judgement on evaluates to ask, or for some causes to deny, for example when the organization is out of credits or has reached a spend limit.

                    - `BetaManagedAgentsGlobToolConfig object`

                      Configuration for the glob tool.

                      - `type: "glob"`

                      - `enabled: boolean`

                      - `name: "glob"`

                      - `permission_policy: BetaManagedAgentsAlwaysAllowPolicy or BetaManagedAgentsAlwaysAskPolicy or BetaManagedAgentsAutoPolicy`

                        Permission policy for tool execution.

                        - `BetaManagedAgentsAlwaysAllowPolicy object`

                          Tool calls are automatically approved without user confirmation.

                        - `BetaManagedAgentsAlwaysAskPolicy object`

                          Tool calls require user confirmation before execution.

                        - `BetaManagedAgentsAutoPolicy object`

                          The server decides each tool call individually: it judges, from the tool, its input, and the session content so far, whether the call is safe to execute or high-risk, and evaluates it to allow when judged safe and to deny when judged high-risk. A call the server cannot reach a judgement on evaluates to ask, or for some causes to deny, for example when the organization is out of credits or has reached a spend limit.

                    - `BetaManagedAgentsGrepToolConfig object`

                      Configuration for the grep tool.

                      - `type: "grep"`

                      - `enabled: boolean`

                      - `name: "grep"`

                      - `permission_policy: BetaManagedAgentsAlwaysAllowPolicy or BetaManagedAgentsAlwaysAskPolicy or BetaManagedAgentsAutoPolicy`

                        Permission policy for tool execution.

                        - `BetaManagedAgentsAlwaysAllowPolicy object`

                          Tool calls are automatically approved without user confirmation.

                        - `BetaManagedAgentsAlwaysAskPolicy object`

                          Tool calls require user confirmation before execution.

                        - `BetaManagedAgentsAutoPolicy object`

                          The server decides each tool call individually: it judges, from the tool, its input, and the session content so far, whether the call is safe to execute or high-risk, and evaluates it to allow when judged safe and to deny when judged high-risk. A call the server cannot reach a judgement on evaluates to ask, or for some causes to deny, for example when the organization is out of credits or has reached a spend limit.

                    - `BetaManagedAgentsWebFetchToolConfig object`

                      Configuration for the web_fetch tool.

                      - `type: "web_fetch"`

                      - `enabled: boolean`

                      - `name: "web_fetch"`

                      - `permission_policy: BetaManagedAgentsAlwaysAllowPolicy or BetaManagedAgentsAlwaysAskPolicy or BetaManagedAgentsAutoPolicy`

                        Permission policy for tool execution.

                        - `BetaManagedAgentsAlwaysAllowPolicy object`

                          Tool calls are automatically approved without user confirmation.

                        - `BetaManagedAgentsAlwaysAskPolicy object`

                          Tool calls require user confirmation before execution.

                        - `BetaManagedAgentsAutoPolicy object`

                          The server decides each tool call individually: it judges, from the tool, its input, and the session content so far, whether the call is safe to execute or high-risk, and evaluates it to allow when judged safe and to deny when judged high-risk. A call the server cannot reach a judgement on evaluates to ask, or for some causes to deny, for example when the organization is out of credits or has reached a spend limit.

                      - `url_sources: BetaManagedAgentsWebFetchURLSources or null`

                        Which sources contribute URLs the tool may fetch, always in the object form. Null when not set, which allows every source.

                        - `client_tool_results: BetaManagedAgentsWebFetchURLSourceToolFilter or null`

                          Which custom tools' results contribute URLs that may be fetched. Null when not set, which allows every custom tool's results.

                          - `BetaManagedAgentsWebFetchURLSourceAll object`

                            Every URL from this source may be fetched. This is the default.

                            - `type: "all"`

                          - `BetaManagedAgentsWebFetchURLSourceNone object`

                            This source contributes no URLs that may be fetched.

                            - `type: "none"`

                          - `BetaManagedAgentsWebFetchURLSourceOnly object`

                            Only the named tools' results contribute URLs that may be fetched.

                            - `type: "only"`

                            - `tools: array of BetaManagedAgentsWebFetchURLSourceToolReference`

                              The tools whose results contribute. Between 1 and 128 entries, each with a different name. An empty list is rejected; use "none" to allow no tool's results.

                              - `type: "tool_reference"`

                                Must be "tool_reference".

                              - `name: string`

                                Name of the tool. Compared exactly, so upper and lower case letters are different.

                                minLength: 1, maxLength: 128

                          - `BetaManagedAgentsWebFetchURLSourceExcept object`

                            Every tool's results contribute URLs that may be fetched, except the named tools' results.

                            - `type: "except"`

                            - `tools: array of BetaManagedAgentsWebFetchURLSourceToolReference`

                              The tools whose results do not contribute. Between 1 and 128 entries, each with a different name. An empty list is rejected; use "all" to leave out no tool's results.

                              - `type: "tool_reference"`

                                Must be "tool_reference".

                              - `name: string`

                                Name of the tool. Compared exactly, so upper and lower case letters are different.

                                minLength: 1, maxLength: 128

                        - `server_tool_results: BetaManagedAgentsWebFetchURLSourceToolFilter or null`

                          Which of the web_search and web_fetch tools' results contribute URLs that may be fetched. Null when not set, which allows both.

                        - `user_input: BetaManagedAgentsWebFetchURLSourceUserInput or null`

                          Whether URLs in the text of user messages may be fetched. Null when not set, which allows them.

                          - `BetaManagedAgentsWebFetchURLSourceAll object`

                            Every URL from this source may be fetched. This is the default.

                          - `BetaManagedAgentsWebFetchURLSourceNone object`

                            This source contributes no URLs that may be fetched.

                      - `allowed_domains: optional array of string`

                      - `blocked_domains: optional array of string`

                      - `max_content_tokens: optional number or null`

                        format: int32

                    - `BetaManagedAgentsWebSearchToolConfig object`

                      Configuration for the web_search tool.

                      - `type: "web_search"`

                      - `enabled: boolean`

                      - `name: "web_search"`

                      - `permission_policy: BetaManagedAgentsAlwaysAllowPolicy or BetaManagedAgentsAlwaysAskPolicy or BetaManagedAgentsAutoPolicy`

                        Permission policy for tool execution.

                        - `BetaManagedAgentsAlwaysAllowPolicy object`

                          Tool calls are automatically approved without user confirmation.

                        - `BetaManagedAgentsAlwaysAskPolicy object`

                          Tool calls require user confirmation before execution.

                        - `BetaManagedAgentsAutoPolicy object`

                          The server decides each tool call individually: it judges, from the tool, its input, and the session content so far, whether the call is safe to execute or high-risk, and evaluates it to allow when judged safe and to deny when judged high-risk. A call the server cannot reach a judgement on evaluates to ask, or for some causes to deny, for example when the organization is out of credits or has reached a spend limit.

                      - `allowed_domains: optional array of string`

                      - `blocked_domains: optional array of string`

                      - `user_location: optional BetaManagedAgentsUserLocation or null`

                        Approximate user location for search result localization.

                        - `type: "approximate"`

                          Location precision. Only "approximate" is supported.

                        - `city: optional string or null`

                          City name.

                          minLength: 1, maxLength: 255

                        - `country: optional string or null`

                          Two-letter ISO 3166-1 country code, uppercase.

                          pattern: ^[A-Z]{2}$

                        - `region: optional string or null`

                          Region or state name.

                          minLength: 1, maxLength: 255

                        - `timezone: optional string or null`

                          IANA timezone identifier, e.g. "America/Los_Angeles".

                          minLength: 1, maxLength: 255

                  - `default_config: BetaManagedAgentsAgentToolsetDefaultConfig`

                    Resolved default configuration for agent tools.

                    - `enabled: boolean`

                    - `permission_policy: BetaManagedAgentsAlwaysAllowPolicy or BetaManagedAgentsAlwaysAskPolicy or BetaManagedAgentsAutoPolicy`

                      Permission policy for tool execution.

                      - `BetaManagedAgentsAlwaysAllowPolicy object`

                        Tool calls are automatically approved without user confirmation.

                      - `BetaManagedAgentsAlwaysAskPolicy object`

                        Tool calls require user confirmation before execution.

                      - `BetaManagedAgentsAutoPolicy object`

                        The server decides each tool call individually: it judges, from the tool, its input, and the session content so far, whether the call is safe to execute or high-risk, and evaluates it to allow when judged safe and to deny when judged high-risk. A call the server cannot reach a judgement on evaluates to ask, or for some causes to deny, for example when the organization is out of credits or has reached a spend limit.

                - `BetaManagedAgentsMCPToolset object`

                  - `type: "mcp_toolset"`

                  - `configs: array of BetaManagedAgentsMCPToolConfig`

                    - `enabled: boolean`

                    - `name: string`

                    - `permission_policy: BetaManagedAgentsAlwaysAllowPolicy or BetaManagedAgentsAlwaysAskPolicy or BetaManagedAgentsAutoPolicy`

                      Permission policy for tool execution.

                      - `BetaManagedAgentsAlwaysAllowPolicy object`

                        Tool calls are automatically approved without user confirmation.

                      - `BetaManagedAgentsAlwaysAskPolicy object`

                        Tool calls require user confirmation before execution.

                      - `BetaManagedAgentsAutoPolicy object`

                        The server decides each tool call individually: it judges, from the tool, its input, and the session content so far, whether the call is safe to execute or high-risk, and evaluates it to allow when judged safe and to deny when judged high-risk. A call the server cannot reach a judgement on evaluates to ask, or for some causes to deny, for example when the organization is out of credits or has reached a spend limit.

                  - `default_config: BetaManagedAgentsMCPToolsetDefaultConfig`

                    Resolved default configuration for all tools from an MCP server.

                    - `enabled: boolean`

                    - `permission_policy: BetaManagedAgentsAlwaysAllowPolicy or BetaManagedAgentsAlwaysAskPolicy or BetaManagedAgentsAutoPolicy`

                      Permission policy for tool execution.

                      - `BetaManagedAgentsAlwaysAllowPolicy object`

                        Tool calls are automatically approved without user confirmation.

                      - `BetaManagedAgentsAlwaysAskPolicy object`

                        Tool calls require user confirmation before execution.

                      - `BetaManagedAgentsAutoPolicy object`

                        The server decides each tool call individually: it judges, from the tool, its input, and the session content so far, whether the call is safe to execute or high-risk, and evaluates it to allow when judged safe and to deny when judged high-risk. A call the server cannot reach a judgement on evaluates to ask, or for some causes to deny, for example when the organization is out of credits or has reached a spend limit.

                  - `mcp_server_name: string`

                - `BetaManagedAgentsCustomTool object`

                  A custom tool as returned in API responses.

                  - `type: "custom"`

                  - `description: string`

                  - `input_schema: BetaManagedAgentsCustomToolInputSchema`

                    JSON Schema for custom tool input parameters.

                    - `type: "object"`

                    - `properties: optional map[unknown] or null`

                    - `required: optional array of string or null`

                  - `name: string`

                  - `permission_policy: optional BetaManagedAgentsAlwaysAllowPolicy or BetaManagedAgentsAlwaysAskPolicy or BetaManagedAgentsAutoPolicy`

                    Permission policy for this tool. Can be absent when none was set, which means always_allow.

                    - `BetaManagedAgentsAlwaysAllowPolicy object`

                      Tool calls are automatically approved without user confirmation.

                    - `BetaManagedAgentsAlwaysAskPolicy object`

                      Tool calls require user confirmation before execution.

                    - `BetaManagedAgentsAutoPolicy object`

                      The server decides each tool call individually: it judges, from the tool, its input, and the session content so far, whether the call is safe to execute or high-risk, and evaluates it to allow when judged safe and to deny when judged high-risk. A call the server cannot reach a judgement on evaluates to ask, or for some causes to deny, for example when the organization is out of credits or has reached a spend limit.

              - `version: number`

                format: int32

            - `BetaManagedAgentsAdvisor object`

              Platform advisor roster entry: a model the session's primary thread may consult mid-turn.

              - `type: "advisor"`

              - `model: string`

                The advisor model id.

        - `BetaManagedAgentsSessionMultiagent20261001 object`

          Resolved multiagent configuration with three members, as copied to the `session` at creation.

          - `type: "multiagent_20261001"`

          - `advisor: BetaManagedAgentsMultiagentAdvisor`

            Whether the session's primary thread can consult an advisor model.

            - `BetaManagedAgentsMultiagentAdvisorEnabled object`

              The session's primary thread can consult `model` mid-turn.

              - `type: "enabled"`

              - `model: string`

                The advisor model id.

            - `BetaManagedAgentsMultiagentAdvisorDisabled object`

              The agent has no advisor.

              - `type: "disabled"`

          - `subagents: BetaManagedAgentsSessionMultiagentSubagents`

            Whether the agent can spawn session threads.

            - `BetaManagedAgentsSessionMultiagentSubagentsEnabled object`

              The agent can spawn session threads.

              - `type: "enabled"`

              - `inline_agents: BetaManagedAgentsMultiagentInlineAgents`

                Whether the agent can define inline agents, which are not saved, when it spawns session threads.

                - `BetaManagedAgentsMultiagentInlineAgentsEnabled object`

                  The agent can define inline agents.

                  - `type: "enabled"`

                - `BetaManagedAgentsMultiagentInlineAgentsDisabled object`

                  The agent cannot define inline agents.

                  - `type: "disabled"`

              - `predefined_agents: array of BetaManagedAgentsSessionThreadAgent`

                Full `agent` definitions of the predefined agents, which are saved agents that this agent can spawn as session threads.

                - `type: "agent"`

                - `id: string`

                - `description: string or null`

                - `execution_identity: BetaManagedAgentsExecutionIdentity`

                  Execution principal snapshotted from the agent at session creation. Always present; `{"type": "service_account"}` when runs carry no customer-named principal.

                - `mcp_servers: array of BetaManagedAgentsMCPServerURLDefinition`

                - `model: BetaManagedAgentsModelConfig`

                  Model identifier and configuration.

                - `name: string`

                - `skills: array of BetaManagedAgentsAnthropicSkill or BetaManagedAgentsCustomSkill`

                - `system: string or null`

                - `tools: array of BetaManagedAgentsAgentToolset20260401 or BetaManagedAgentsMCPToolset or BetaManagedAgentsCustomTool`

                - `version: number`

                  format: int32

            - `BetaManagedAgentsMultiagentSubagentsDisabled object`

              The agent cannot spawn session threads.

              - `type: "disabled"`

          - `workflows: BetaManagedAgentsSessionMultiagentWorkflows`

            Whether the agent can start workflow runs.

            - `BetaManagedAgentsSessionMultiagentWorkflowsEnabled object`

              The agent can start workflow runs.

              - `type: "enabled"`

              - `inline_agents: BetaManagedAgentsMultiagentInlineAgents`

                Whether a run's plan can define inline agents, which are not saved.

              - `predefined_agents: array of BetaManagedAgentsSessionThreadAgent`

                Full `agent` definitions of the predefined agents, which are saved agents that a run's plan can use.

                - `type: "agent"`

                - `id: string`

                - `description: string or null`

                - `execution_identity: BetaManagedAgentsExecutionIdentity`

                  Execution principal snapshotted from the agent at session creation. Always present; `{"type": "service_account"}` when runs carry no customer-named principal.

                - `mcp_servers: array of BetaManagedAgentsMCPServerURLDefinition`

                - `model: BetaManagedAgentsModelConfig`

                  Model identifier and configuration.

                - `name: string`

                - `skills: array of BetaManagedAgentsAnthropicSkill or BetaManagedAgentsCustomSkill`

                - `system: string or null`

                - `tools: array of BetaManagedAgentsAgentToolset20260401 or BetaManagedAgentsMCPToolset or BetaManagedAgentsCustomTool`

                - `version: number`

                  format: int32

            - `BetaManagedAgentsMultiagentWorkflowsDisabled object`

              The agent cannot start workflow runs.

              - `type: "disabled"`

      - `name: string`

      - `skills: array of BetaManagedAgentsAnthropicSkill or BetaManagedAgentsCustomSkill`

        - `BetaManagedAgentsAnthropicSkill object`

          A resolved Anthropic-managed skill.

        - `BetaManagedAgentsCustomSkill object`

          A resolved user-created custom skill.

      - `system: string or null`

      - `tools: array of BetaManagedAgentsAgentToolset20260401 or BetaManagedAgentsMCPToolset or BetaManagedAgentsCustomTool`

        - `BetaManagedAgentsAgentToolset20260401 object`

        - `BetaManagedAgentsMCPToolset object`

        - `BetaManagedAgentsCustomTool object`

          A custom tool as returned in API responses.

      - `version: number`

        format: int32

    - `budget: optional BetaManagedAgentsBudgetLimit or null`

      The session's budget after the update: the new budget when set or replaced, or null when the update removed it. Present only when the update changed the budget.

      - `type: "limit"`

      - `max_list_cost: BetaMonetaryAmount`

        Maximum list cost the session may accrue. List price is used regardless of any negotiated discount, so the cap fires at or before the actual charge.

        - `amount: string`

          Amount in minor units of the currency, as an integer decimal string with no leading zeros: "2500" is $25.00 and "50" is fifty cents. A string rather than a number so no float rounding is ever applied.

          maxLength: 19, pattern: ^(0|[1-9]\d*)$

        - `currency: BetaCurrency`

          Uppercase ISO-4217 currency code. `USD` is the only currency currently supported; the accepted set is closed and grows only when a new currency is priced.

    - `metadata: optional map[string]`

      The session's full metadata bag after the update. Present when the update set non-empty metadata; absent when metadata was unchanged or cleared to empty.

    - `title: optional string or null`

      The session's new title. Present only when the update changed it.

  - `BetaManagedAgentsStartEvent object`

    Opens a preview of a buffered event. Carries the previewed event's type and id only. Followed by zero or more event_delta events with the same event id, normally concluded by the buffered event carrying that id. If the producing model request ends without that event (an error or interrupt mid-stream), its terminal span.model_request_end closes the preview. Only sent on stream connections that opt in via event_deltas; never appears in event history.

    - `type: "event_start"`

    - `event: BetaManagedAgentsStartEventPreview`

      The previewed event's type and id. The event type determines which delta types the preview's event_delta events carry: agent.message events stream content_delta fragments; agent.thinking previews are start-only — no deltas follow, and the buffered agent.thinking with the same id concludes them.

      - `BetaManagedAgentsAgentMessagePreview object`

        - `type: "agent.message"`

        - `id: string`

          The id the buffered agent.message will carry if it is emitted. Matches the event_id on this preview's event_delta events.

      - `BetaManagedAgentsAgentThinkingPreview object`

        - `type: "agent.thinking"`

        - `id: string`

          The id the buffered agent.thinking will carry if it is emitted. Start-only — no event_delta events follow.

  - `BetaManagedAgentsDeltaEvent object`

    An incremental update to an event that is still being streamed. Deltas are best-effort and may stop early; when the buffered event with id == event_id is produced it carries the complete content. A model request that ends early (an error or interrupt) produces no buffered event — its terminal span.model_request_end closes the preview. Only sent on stream connections that opt in via event_deltas; never appears in event history.

    - `type: "event_delta"`

    - `delta: BetaManagedAgentsDeltaContent`

      One fragment of the previewed event. The delta type is named for the previewed event's field it streams into: agent.message events stream content_delta fragments, each a partial element of the content array.

      - `type: "content_delta"`

      - `content: BetaManagedAgentsTextBlock`

        A partial element of the content array at index, typed like the element itself — the same shape the buffered agent.message carries in content.

      - `index: optional number`

        Which entry in the previewed event's content array this fragment lands in. Insert content as that entry when the index is new; append to the existing entry otherwise.

    - `event_id: string`

      The id of the event being previewed. Matches event.id on the corresponding event_start and the buffered event that reconciles the preview.

  - `BetaManagedAgentsSystemMessageEvent object`

    A mid-conversation system message event. Carries system-role content that is appended to the session as a `role: "system"` turn.

    - `type: "system.message"`

    - `id: string`

      Unique identifier for this event.

    - `content: array of BetaManagedAgentsSystemContentBlock`

      System content blocks. Text-only.

      - `type: "text"`

      - `text: string`

        The text content.

        minLength: 1

    - `processed_at: optional string or null`

      Timestamp when this system message was processed.

      format: date-time

  - `BetaManagedAgentsSessionUsageEvent object`

    Periodic snapshot of the session's cumulative usage and tracked list cost.

    - `type: "session.usage"`

    - `id: string`

      Unique identifier for this event.

    - `processed_at: string`

      Timestamp when the snapshot was taken.

      format: date-time

    - `usage: BetaManagedAgentsSessionUsageSnapshot`

      The session's cumulative usage at the snapshot time.

      - `active_seconds: optional number`

        Cumulative time in seconds during which the session had at least one thread in running status. Overlapping activity from concurrent threads is counted once. This is the duration the session's runtime cost is priced on.

        format: double

      - `cache_creation: optional BetaManagedAgentsCacheCreationUsage`

        Tokens used to create prompt cache entries, broken down by cache TTL.

        - `ephemeral_1h_input_tokens: optional number`

          Tokens used to create 1-hour ephemeral cache entries.

          format: int64

        - `ephemeral_5m_input_tokens: optional number`

          Tokens used to create 5-minute ephemeral cache entries.

          format: int64

      - `cache_read_input_tokens: optional number`

        Total tokens read from prompt cache.

        format: int64

      - `input_tokens: optional number`

        Total input tokens consumed across all turns.

        format: int64

      - `list_cost: optional BetaMonetaryAmount`

        Cumulative list cost of the session across all turns, priced at public list rates.

      - `output_tokens: optional number`

        Total output tokens generated across all turns.

        format: int64

      - `server_tool_use: optional BetaManagedAgentsServerToolUsage`

        Cumulative server-executed tool usage across all turns.

        - `web_fetch_requests: optional number`

          Number of server-executed web fetch requests.

          format: int32

        - `web_search_requests: optional number`

          Number of server-executed web search requests.

          format: int32

    - `budget: optional BetaManagedAgentsBudgetLimit or null`

      The session's configured budget at the snapshot time, or null when the session has no budget.

  - `BetaManagedAgentsWorkflowRunCreatedEvent object`

    A workflow run was created. A workflow run is background work that the session's agent starts. Emitted once per run, before the run's other `workflow_run.*` events.

    - `type: "workflow_run.created"`

    - `id: string`

      Unique identifier for this event.

    - `description: string or null`

      Description that the agent gave the run, passed on as written, or `null` if it gave none.

    - `name: string`

      Name that the agent gave the run, passed on as written, or a name that the server assigned.

    - `phases: array of BetaManagedAgentsWorkflowRunPhase`

      The phases that the run's plan declares, in the plan's order. Can be empty.

      - `id: string`

        Unique identifier for the phase.

      - `description: string or null`

        Description that the agent gave the phase, passed on as written, or `null` if it gave none.

      - `name: string`

        Name that the agent gave the phase, passed on as written.

    - `processed_at: string`

      Timestamp when this event was processed.

      format: date-time

    - `workflow_run_id: string`

      Identifier of the run. The same value is on all of the run's `workflow_run.*` events.

  - `BetaManagedAgentsWorkflowRunStatusEndedEvent object`

    A workflow run ended. Emitted once per run, as the last of the run's `workflow_run.*` events.

    - `type: "workflow_run.status_ended"`

    - `id: string`

      Unique identifier for this event.

    - `processed_at: string`

      Timestamp when this event was processed.

      format: date-time

    - `result: BetaManagedAgentsWorkflowRunResult`

      How the run ended.

      - `BetaManagedAgentsWorkflowRunResultCompleted object`

        The run's plan, a program that the agent wrote, finished. This does not say whether the work succeeded.

        - `type: "completed"`

      - `BetaManagedAgentsWorkflowRunResultErrorObject object`

        The run failed or reached its time limit.

        - `type: "error"`

        - `error: BetaManagedAgentsWorkflowRunErrorObject`

          Why the run did not finish.

          - `BetaManagedAgentsTimeoutWorkflowRunErrorObject object`

            The run reached its time limit.

            - `type: "timeout_error"`

            - `message: string`

              Short explanation written by the server. It never contains content from the run or its agents.

          - `BetaManagedAgentsProgramWorkflowRunErrorObject object`

            The plan, a program that the agent wrote, failed, or the server refused it.

            - `type: "program_error"`

            - `message: string`

              Short explanation written by the server. It never contains content from the run or its agents.

          - `BetaManagedAgentsUnknownWorkflowRunErrorObject object`

            A failure that has no type of its own.

            - `type: "unknown_error"`

            - `message: string`

              Short explanation written by the server. It never contains content from the run or its agents.

          - `BetaManagedAgentsThreadLimitWorkflowRunErrorObject object`

            The run exceeded the limit on the number of threads that a run can create.

            - `type: "thread_limit_error"`

            - `message: string`

              Short explanation written by the server. It never contains content from the run or its agents.

          - `BetaManagedAgentsMaxWorkflowRunsWorkflowRunErrorObject object`

            No run was created, because the session was at its limit of open workflow runs, which are runs that have not ended. Only `workflow_run.error` carries this type.

            - `type: "max_workflow_runs_error"`

            - `message: string`

              Short explanation written by the server. It never contains content from the run or its agents.

      - `BetaManagedAgentsWorkflowRunResultStopped object`

        The agent stopped the run.

        - `type: "stopped"`

    - `workflow_run_id: string`

      Identifier of the run. The same value is on all of the run's `workflow_run.*` events.

  - `BetaManagedAgentsWorkflowRunPhaseStartedEvent object`

    A workflow run's plan entered a phase.

    - `type: "workflow_run.phase_started"`

    - `id: string`

      Unique identifier for this event.

    - `processed_at: string`

      Timestamp when this event was processed.

      format: date-time

    - `workflow_run_id: string`

      Identifier of the run. The same value is on all of the run's `workflow_run.*` events.

    - `workflow_run_phase_id: string`

      Identifier of the phase, as in `phases` on the run's `workflow_run.created` event.

  - `BetaManagedAgentsWorkflowRunPhaseEndedEvent object`

    A workflow run's plan left a phase, or the run's end closed it. Emitted once for every `workflow_run.phase_started` event, before the run's `workflow_run.status_ended` event. The event does not say whether the plan finished the phase's work, or why it left.

    - `type: "workflow_run.phase_ended"`

    - `id: string`

      Unique identifier for this event.

    - `phase_started_id: string`

      Identifier of the `workflow_run.phase_started` event that opened the phase.

    - `processed_at: string`

      Timestamp when this event was processed.

      format: date-time

    - `workflow_run_id: string`

      Identifier of the run. The same value is on all of the run's `workflow_run.*` events.

    - `workflow_run_phase_id: string`

      Identifier of the phase, as in `phases` on the run's `workflow_run.created` event.

  - `BetaManagedAgentsWorkflowRunStatusRunningEvent object`

    A workflow run is running. Emitted when the run starts to execute, and each time it resumes after being idle. A run that starts idle emits `workflow_run.status_idle` first.

    - `type: "workflow_run.status_running"`

    - `id: string`

      Unique identifier for this event.

    - `processed_at: string`

      Timestamp when this event was processed.

      format: date-time

    - `workflow_run_id: string`

      Identifier of the run. The same value is on all of the run's `workflow_run.*` events.

  - `BetaManagedAgentsWorkflowRunStatusIdleEvent object`

    A workflow run is idle. Emitted each time the run goes idle, whatever the cause. If the run ends while idle, no `workflow_run.status_running` comes between this event and its `workflow_run.status_ended`.

    - `type: "workflow_run.status_idle"`

    - `id: string`

      Unique identifier for this event.

    - `processed_at: string`

      Timestamp when this event was processed.

      format: date-time

    - `workflow_run_id: string`

      Identifier of the run. The same value is on all of the run's `workflow_run.*` events.

  - `BetaManagedAgentsWorkflowRunErrorEvent object`

    A workflow run met an error, or an error kept a run from being created. A run that ends with a `result.type` of `error` emits this event before its `workflow_run.status_ended`, with the same `error`.

    - `type: "workflow_run.error"`

    - `id: string`

      Unique identifier for this event.

    - `error: BetaManagedAgentsWorkflowRunErrorObject`

      Why the run did not finish, or was not created.

    - `processed_at: string`

      Timestamp when this event was processed.

      format: date-time

    - `workflow_run_id: string or null`

      Identifier of the run that met the error, or `null` when the error kept a run from being created.

### Beta Managed Agents System Message Event Params

- `BetaManagedAgentsSystemMessageEventParams object`

  Privileged context for the accompanying turn and all subsequent turns, appended to the session's system context as a `role: "system"` turn rather than replacing the top-level system prompt. At most one per request: it must be the final event and immediately follow the `user.message`, `user.tool_result`, or `user.custom_tool_result` it accompanies. Only supported on models that accept mid-conversation system messages.

  - `type: "system.message"`

  - `content: array of BetaManagedAgentsSystemContentBlock`

    System content blocks to append. Text-only.

    - `type: "text"`

    - `text: string`

      The text content.

      minLength: 1

### Beta Managed Agents Text Block

- `BetaManagedAgentsTextBlock object`

  Regular text content.

  - `type: "text"`

  - `text: string`

    The text content.

    minLength: 1

### Beta Managed Agents Text Rubric

- `BetaManagedAgentsTextRubric object`

  Rubric content provided inline as text.

  - `type: "text"`

  - `content: string`

    Rubric content. Plain text or markdown — the grader treats it as freeform text.

### Beta Managed Agents Text Rubric Params

- `BetaManagedAgentsTextRubricParams object`

  Rubric content provided inline as text.

  - `type: "text"`

  - `content: string`

    Rubric content. Plain text or markdown — the grader treats it as freeform text. Maximum 262144 characters.

    maxLength: 262144

### Beta Managed Agents Thread Limit Workflow Run Error Object

- `BetaManagedAgentsThreadLimitWorkflowRunErrorObject object`

  The run exceeded the limit on the number of threads that a run can create.

  - `type: "thread_limit_error"`

  - `message: string`

    Short explanation written by the server. It never contains content from the run or its agents.

### Beta Managed Agents Timeout Workflow Run Error Object

- `BetaManagedAgentsTimeoutWorkflowRunErrorObject object`

  The run reached its time limit.

  - `type: "timeout_error"`

  - `message: string`

    Short explanation written by the server. It never contains content from the run or its agents.

### Beta Managed Agents Tool Use Limit Reached Error Object

- `BetaManagedAgentsToolUseLimitReachedErrorObject object`

  The turn stopped at one of two limits on tool use, not because a request failed. One limit is on tool-use rounds (one model response that calls tools, plus running those tools, is one round). The other is on model responses in a row that each request a single tool call and are cut off by the model's output or context limit before the call is complete. None of those calls runs. `message` states the limit that applied. The thread goes idle with `stop_reason: retries_exhausted` (a child thread then terminates); the next `user.message` starts a new turn. If the session has `async_tools` enabled, the thread can stay `running` first. It can also go idle with `requires_action`, without terminating, if a tool call still waits on the client.

  - `type: "tool_use_limit_reached_error"`

  - `message: string`

    Human-readable error description.

  - `retry_status: BetaManagedAgentsRetryStatusRetrying or BetaManagedAgentsRetryStatusExhausted or BetaManagedAgentsRetryStatusTerminal`

    What the client should do next.

    - `BetaManagedAgentsRetryStatusRetrying object`

      The server is retrying automatically. Client should wait; the same error type may fire again as retrying, then once as exhausted when the retry budget runs out.

      - `type: "retrying"`

    - `BetaManagedAgentsRetryStatusExhausted object`

      This turn is dead and the session returns to idle. Client may send a new prompt. User messages that the agent has not yet read stay queued for a later turn. If the session has `async_tools` enabled, it can stay `running` with no time limit. The client can send a new prompt before it goes idle, which can end open tool calls. It can also go idle with `requires_action` if a tool call still waits on the client.

      - `type: "exhausted"`

    - `BetaManagedAgentsRetryStatusTerminal object`

      The session encountered a terminal error and will transition to `terminated` state.

      - `type: "terminal"`

### Beta Managed Agents Unknown Error Object

- `BetaManagedAgentsUnknownErrorObject object`

  An unknown or unexpected error occurred during session execution. A fallback variant; clients that don't recognize a new error code can match on `retry_status` and `message` alone.

  - `type: "unknown_error"`

  - `message: string`

    Human-readable error description.

  - `retry_status: BetaManagedAgentsRetryStatusRetrying or BetaManagedAgentsRetryStatusExhausted or BetaManagedAgentsRetryStatusTerminal`

    What the client should do next.

    - `BetaManagedAgentsRetryStatusRetrying object`

      The server is retrying automatically. Client should wait; the same error type may fire again as retrying, then once as exhausted when the retry budget runs out.

      - `type: "retrying"`

    - `BetaManagedAgentsRetryStatusExhausted object`

      This turn is dead and the session returns to idle. Client may send a new prompt. User messages that the agent has not yet read stay queued for a later turn. If the session has `async_tools` enabled, it can stay `running` with no time limit. The client can send a new prompt before it goes idle, which can end open tool calls. It can also go idle with `requires_action` if a tool call still waits on the client.

      - `type: "exhausted"`

    - `BetaManagedAgentsRetryStatusTerminal object`

      The session encountered a terminal error and will transition to `terminated` state.

      - `type: "terminal"`

### Beta Managed Agents Unknown Workflow Run Error Object

- `BetaManagedAgentsUnknownWorkflowRunErrorObject object`

  A failure that has no type of its own.

  - `type: "unknown_error"`

  - `message: string`

    Short explanation written by the server. It never contains content from the run or its agents.

### Beta Managed Agents URL Document Source

- `BetaManagedAgentsURLDocumentSource object`

  Document referenced by URL.

  - `type: "url"`

  - `url: string`

    URL of the document to fetch.

    minLength: 1

### Beta Managed Agents URL Image Source

- `BetaManagedAgentsURLImageSource object`

  Image referenced by URL.

  - `type: "url"`

  - `url: string`

    URL of the image to fetch.

    minLength: 1

### Beta Managed Agents User Custom Tool Result Event

- `BetaManagedAgentsUserCustomToolResultEvent object`

  Event sent by the client providing the result of a custom tool execution.

  - `type: "user.custom_tool_result"`

  - `id: string`

    Unique identifier for this event.

  - `custom_tool_use_id: string`

    The id of the `agent.custom_tool_use` event this result corresponds to. A `session.status_idle` [event's](https://platform.claude.com/docs/en/api/beta/sessions/events/list?sdk=http#beta_managed_agents_session_requires_action.event_ids) `stop_reason.event_ids` field can also list the id, but that event can come much later, or never.

  - `content: optional array of BetaManagedAgentsTextBlock or BetaManagedAgentsImageBlock or BetaManagedAgentsDocumentBlock or BetaManagedAgentsSearchResultBlock`

    The result content returned by the tool.

    - `BetaManagedAgentsTextBlock object`

      Regular text content.

      - `type: "text"`

      - `text: string`

        The text content.

        minLength: 1

    - `BetaManagedAgentsImageBlock object`

      Image content specified directly as base64 data or as a reference via a URL.

      - `type: "image"`

      - `source: BetaManagedAgentsBase64ImageSource or BetaManagedAgentsURLImageSource or BetaManagedAgentsFileImageSource`

        The source of the image data.

        - `BetaManagedAgentsBase64ImageSource object`

          Base64-encoded image data.

          - `type: "base64"`

          - `data: string`

            Base64-encoded image data.

            minLength: 1

          - `media_type: string`

            MIME type of the image (e.g., "image/png", "image/jpeg", "image/gif", "image/webp").

            minLength: 1

        - `BetaManagedAgentsURLImageSource object`

          Image referenced by URL.

          - `type: "url"`

          - `url: string`

            URL of the image to fetch.

            minLength: 1

        - `BetaManagedAgentsFileImageSource object`

          Image referenced by file ID.

          - `type: "file"`

          - `file_id: string`

            ID of a previously uploaded file.

            minLength: 1

    - `BetaManagedAgentsDocumentBlock object`

      Document content, either specified directly as base64 data, as text, or as a reference via a URL.

      - `type: "document"`

      - `source: BetaManagedAgentsBase64DocumentSource or BetaManagedAgentsPlainTextDocumentSource or BetaManagedAgentsURLDocumentSource or BetaManagedAgentsFileDocumentSource`

        The source of the document data.

        - `BetaManagedAgentsBase64DocumentSource object`

          Base64-encoded document data.

          - `type: "base64"`

          - `data: string`

            Base64-encoded document data.

            minLength: 1

          - `media_type: string`

            MIME type of the document (e.g., "application/pdf").

            minLength: 1

        - `BetaManagedAgentsPlainTextDocumentSource object`

          Plain text document content.

          - `type: "text"`

          - `data: string`

            The plain text content.

            minLength: 1

          - `media_type: "text/plain"`

            MIME type of the text content. Must be "text/plain".

        - `BetaManagedAgentsURLDocumentSource object`

          Document referenced by URL.

          - `type: "url"`

          - `url: string`

            URL of the document to fetch.

            minLength: 1

        - `BetaManagedAgentsFileDocumentSource object`

          Document referenced by file ID.

          - `type: "file"`

          - `file_id: string`

            ID of a previously uploaded file.

            minLength: 1

      - `context: optional string or null`

        Additional context about the document for the model.

      - `title: optional string or null`

        The title of the document.

    - `BetaManagedAgentsSearchResultBlock object`

      A block containing a web search result.

      - `type: "search_result"`

      - `citations: BetaManagedAgentsSearchResultCitations`

        Citation settings for this search result.

        - `enabled: boolean`

          Whether citations are enabled for this search result.

      - `content: array of BetaManagedAgentsSearchResultContent`

        Array of text content blocks from the search result.

        - `type: "text"`

        - `text: string`

          The text content.

          minLength: 1

      - `source: string`

        The URL source of the search result.

        minLength: 1

      - `title: string`

        The title of the search result.

        minLength: 1

  - `is_error: optional boolean or null`

    Whether the tool execution resulted in an error.

  - `processed_at: optional string or null`

    Timestamp when this result was processed.

    format: date-time

  - `session_thread_id: optional string or null`

    Set by the server to the subagent thread this result was routed to. Omitted when it was routed to the primary thread.

### Beta Managed Agents User Custom Tool Result Event Params

- `BetaManagedAgentsUserCustomToolResultEventParams object`

  Parameters for providing the result of a custom tool execution.

  - `type: "user.custom_tool_result"`

  - `custom_tool_use_id: string`

    The id of the `agent.custom_tool_use` event this result corresponds to. A `session.status_idle` [event's](https://platform.claude.com/docs/en/api/beta/sessions/events/list?sdk=http#beta_managed_agents_session_requires_action.event_ids) `stop_reason.event_ids` field can also list the id, but that event can come much later, or never.

    minLength: 1, maxLength: 128

  - `content: optional array of BetaManagedAgentsTextBlock or BetaManagedAgentsImageBlock or BetaManagedAgentsDocumentBlock or BetaManagedAgentsSearchResultBlock`

    The result content returned by the tool.

    - `BetaManagedAgentsTextBlock object`

      Regular text content.

      - `type: "text"`

      - `text: string`

        The text content.

        minLength: 1

    - `BetaManagedAgentsImageBlock object`

      Image content specified directly as base64 data or as a reference via a URL.

      - `type: "image"`

      - `source: BetaManagedAgentsBase64ImageSource or BetaManagedAgentsURLImageSource or BetaManagedAgentsFileImageSource`

        The source of the image data.

        - `BetaManagedAgentsBase64ImageSource object`

          Base64-encoded image data.

          - `type: "base64"`

          - `data: string`

            Base64-encoded image data.

            minLength: 1

          - `media_type: string`

            MIME type of the image (e.g., "image/png", "image/jpeg", "image/gif", "image/webp").

            minLength: 1

        - `BetaManagedAgentsURLImageSource object`

          Image referenced by URL.

          - `type: "url"`

          - `url: string`

            URL of the image to fetch.

            minLength: 1

        - `BetaManagedAgentsFileImageSource object`

          Image referenced by file ID.

          - `type: "file"`

          - `file_id: string`

            ID of a previously uploaded file.

            minLength: 1

    - `BetaManagedAgentsDocumentBlock object`

      Document content, either specified directly as base64 data, as text, or as a reference via a URL.

      - `type: "document"`

      - `source: BetaManagedAgentsBase64DocumentSource or BetaManagedAgentsPlainTextDocumentSource or BetaManagedAgentsURLDocumentSource or BetaManagedAgentsFileDocumentSource`

        The source of the document data.

        - `BetaManagedAgentsBase64DocumentSource object`

          Base64-encoded document data.

          - `type: "base64"`

          - `data: string`

            Base64-encoded document data.

            minLength: 1

          - `media_type: string`

            MIME type of the document (e.g., "application/pdf").

            minLength: 1

        - `BetaManagedAgentsPlainTextDocumentSource object`

          Plain text document content.

          - `type: "text"`

          - `data: string`

            The plain text content.

            minLength: 1

          - `media_type: "text/plain"`

            MIME type of the text content. Must be "text/plain".

        - `BetaManagedAgentsURLDocumentSource object`

          Document referenced by URL.

          - `type: "url"`

          - `url: string`

            URL of the document to fetch.

            minLength: 1

        - `BetaManagedAgentsFileDocumentSource object`

          Document referenced by file ID.

          - `type: "file"`

          - `file_id: string`

            ID of a previously uploaded file.

            minLength: 1

      - `context: optional string or null`

        Additional context about the document for the model.

      - `title: optional string or null`

        The title of the document.

    - `BetaManagedAgentsSearchResultBlock object`

      A block containing a web search result.

      - `type: "search_result"`

      - `citations: BetaManagedAgentsSearchResultCitations`

        Citation settings for this search result.

        - `enabled: boolean`

          Whether citations are enabled for this search result.

      - `content: array of BetaManagedAgentsSearchResultContent`

        Array of text content blocks from the search result.

        - `type: "text"`

        - `text: string`

          The text content.

          minLength: 1

      - `source: string`

        The URL source of the search result.

        minLength: 1

      - `title: string`

        The title of the search result.

        minLength: 1

  - `is_error: optional boolean or null`

    Whether the tool execution resulted in an error.

### Beta Managed Agents User Define Outcome Event

- `BetaManagedAgentsUserDefineOutcomeEvent object`

  Echo of a `user.define_outcome` input event. Carries the server-generated `outcome_id` that subsequent `span.outcome_evaluation_*` events reference.

  - `type: "user.define_outcome"`

  - `id: string`

    Unique identifier for this event.

  - `description: string`

    What the agent should produce. Copied from the input event.

  - `max_iterations: number or null`

    Evaluate-then-revise cycles before giving up. Default 3, max 20.

    format: int32

  - `outcome_id: string`

    Server-generated `outc_` ID for this outcome. Referenced by `span.outcome_evaluation_*` events and the session's `outcome_evaluations` list.

  - `processed_at: string`

    Timestamp when the outcome was accepted.

    format: date-time

  - `rubric: BetaManagedAgentsFileRubric or BetaManagedAgentsTextRubric`

    How to grade the outcome. File rubrics are currently resolved to their text content; clients should handle both variants.

    - `BetaManagedAgentsFileRubric object`

      Rubric referenced by a file uploaded via the Files API.

      - `type: "file"`

      - `file_id: string`

        ID of the rubric file.

    - `BetaManagedAgentsTextRubric object`

      Rubric content provided inline as text.

      - `type: "text"`

      - `content: string`

        Rubric content. Plain text or markdown — the grader treats it as freeform text.

### Beta Managed Agents User Define Outcome Event Params

- `BetaManagedAgentsUserDefineOutcomeEventParams object`

  Parameters for defining an outcome the agent should work toward. The agent begins work on receipt.

  - `type: "user.define_outcome"`

  - `description: string`

    What the agent should produce. This is the task specification.

  - `rubric: BetaManagedAgentsFileRubricParams or BetaManagedAgentsTextRubricParams`

    How to grade the outcome. Text or file reference.

    - `BetaManagedAgentsFileRubricParams object`

      Rubric referenced by a file uploaded via the Files API.

      - `type: "file"`

      - `file_id: string`

        ID of the rubric file.

    - `BetaManagedAgentsTextRubricParams object`

      Rubric content provided inline as text.

      - `type: "text"`

      - `content: string`

        Rubric content. Plain text or markdown — the grader treats it as freeform text. Maximum 262144 characters.

        maxLength: 262144

  - `max_iterations: optional number or null`

    Eval→revision cycles before giving up. Default 3, max 20.

    format: int32

### Beta Managed Agents User Interrupt Event

- `BetaManagedAgentsUserInterruptEvent object`

  An interrupt event that pauses agent execution and returns control to the user.

  - `type: "user.interrupt"`

  - `id: string`

    Unique identifier for this event.

  - `processed_at: optional string or null`

    Timestamp when the interrupt was processed.

    format: date-time

  - `session_thread_id: optional string or null`

    If absent, interrupts every non-archived thread in a multiagent session (or the primary alone in a single-agent session). If present, interrupts only the named thread.

### Beta Managed Agents User Interrupt Event Params

- `BetaManagedAgentsUserInterruptEventParams object`

  Parameters for sending an interrupt to pause the agent.

  - `type: "user.interrupt"`

  - `session_thread_id: optional string or null`

    If absent, interrupts every non-archived thread in a multiagent session (or the primary alone in a single-agent session). If present, interrupts only the named thread.

### Beta Managed Agents User Message Event

- `BetaManagedAgentsUserMessageEvent object`

  A user message event in the session conversation.

  - `type: "user.message"`

  - `id: string`

    Unique identifier for this event.

  - `content: array of BetaManagedAgentsTextBlock or BetaManagedAgentsImageBlock or BetaManagedAgentsDocumentBlock or BetaManagedAgentsRedactedBlock`

    Array of content blocks comprising the user message.

    - `BetaManagedAgentsTextBlock object`

      Regular text content.

      - `type: "text"`

      - `text: string`

        The text content.

        minLength: 1

    - `BetaManagedAgentsImageBlock object`

      Image content specified directly as base64 data or as a reference via a URL.

      - `type: "image"`

      - `source: BetaManagedAgentsBase64ImageSource or BetaManagedAgentsURLImageSource or BetaManagedAgentsFileImageSource`

        The source of the image data.

        - `BetaManagedAgentsBase64ImageSource object`

          Base64-encoded image data.

          - `type: "base64"`

          - `data: string`

            Base64-encoded image data.

            minLength: 1

          - `media_type: string`

            MIME type of the image (e.g., "image/png", "image/jpeg", "image/gif", "image/webp").

            minLength: 1

        - `BetaManagedAgentsURLImageSource object`

          Image referenced by URL.

          - `type: "url"`

          - `url: string`

            URL of the image to fetch.

            minLength: 1

        - `BetaManagedAgentsFileImageSource object`

          Image referenced by file ID.

          - `type: "file"`

          - `file_id: string`

            ID of a previously uploaded file.

            minLength: 1

    - `BetaManagedAgentsDocumentBlock object`

      Document content, either specified directly as base64 data, as text, or as a reference via a URL.

      - `type: "document"`

      - `source: BetaManagedAgentsBase64DocumentSource or BetaManagedAgentsPlainTextDocumentSource or BetaManagedAgentsURLDocumentSource or BetaManagedAgentsFileDocumentSource`

        The source of the document data.

        - `BetaManagedAgentsBase64DocumentSource object`

          Base64-encoded document data.

          - `type: "base64"`

          - `data: string`

            Base64-encoded document data.

            minLength: 1

          - `media_type: string`

            MIME type of the document (e.g., "application/pdf").

            minLength: 1

        - `BetaManagedAgentsPlainTextDocumentSource object`

          Plain text document content.

          - `type: "text"`

          - `data: string`

            The plain text content.

            minLength: 1

          - `media_type: "text/plain"`

            MIME type of the text content. Must be "text/plain".

        - `BetaManagedAgentsURLDocumentSource object`

          Document referenced by URL.

          - `type: "url"`

          - `url: string`

            URL of the document to fetch.

            minLength: 1

        - `BetaManagedAgentsFileDocumentSource object`

          Document referenced by file ID.

          - `type: "file"`

          - `file_id: string`

            ID of a previously uploaded file.

            minLength: 1

      - `context: optional string or null`

        Additional context about the document for the model.

      - `title: optional string or null`

        The title of the document.

    - `BetaManagedAgentsRedactedBlock object`

      Placeholder for content withheld by Anthropic model policy.

      - `type: "redacted"`

  - `processed_at: optional string or null`

    Timestamp when the agent finished processing this message.

    format: date-time

### Beta Managed Agents User Message Event Params

- `BetaManagedAgentsUserMessageEventParams object`

  Parameters for sending a user message to the session.

  - `type: "user.message"`

  - `content: array of BetaManagedAgentsTextBlock or BetaManagedAgentsImageBlock or BetaManagedAgentsDocumentBlock or BetaManagedAgentsRedactedBlock`

    Array of content blocks for the user message.

    - `BetaManagedAgentsTextBlock object`

      Regular text content.

      - `type: "text"`

      - `text: string`

        The text content.

        minLength: 1

    - `BetaManagedAgentsImageBlock object`

      Image content specified directly as base64 data or as a reference via a URL.

      - `type: "image"`

      - `source: BetaManagedAgentsBase64ImageSource or BetaManagedAgentsURLImageSource or BetaManagedAgentsFileImageSource`

        The source of the image data.

        - `BetaManagedAgentsBase64ImageSource object`

          Base64-encoded image data.

          - `type: "base64"`

          - `data: string`

            Base64-encoded image data.

            minLength: 1

          - `media_type: string`

            MIME type of the image (e.g., "image/png", "image/jpeg", "image/gif", "image/webp").

            minLength: 1

        - `BetaManagedAgentsURLImageSource object`

          Image referenced by URL.

          - `type: "url"`

          - `url: string`

            URL of the image to fetch.

            minLength: 1

        - `BetaManagedAgentsFileImageSource object`

          Image referenced by file ID.

          - `type: "file"`

          - `file_id: string`

            ID of a previously uploaded file.

            minLength: 1

    - `BetaManagedAgentsDocumentBlock object`

      Document content, either specified directly as base64 data, as text, or as a reference via a URL.

      - `type: "document"`

      - `source: BetaManagedAgentsBase64DocumentSource or BetaManagedAgentsPlainTextDocumentSource or BetaManagedAgentsURLDocumentSource or BetaManagedAgentsFileDocumentSource`

        The source of the document data.

        - `BetaManagedAgentsBase64DocumentSource object`

          Base64-encoded document data.

          - `type: "base64"`

          - `data: string`

            Base64-encoded document data.

            minLength: 1

          - `media_type: string`

            MIME type of the document (e.g., "application/pdf").

            minLength: 1

        - `BetaManagedAgentsPlainTextDocumentSource object`

          Plain text document content.

          - `type: "text"`

          - `data: string`

            The plain text content.

            minLength: 1

          - `media_type: "text/plain"`

            MIME type of the text content. Must be "text/plain".

        - `BetaManagedAgentsURLDocumentSource object`

          Document referenced by URL.

          - `type: "url"`

          - `url: string`

            URL of the document to fetch.

            minLength: 1

        - `BetaManagedAgentsFileDocumentSource object`

          Document referenced by file ID.

          - `type: "file"`

          - `file_id: string`

            ID of a previously uploaded file.

            minLength: 1

      - `context: optional string or null`

        Additional context about the document for the model.

      - `title: optional string or null`

        The title of the document.

    - `BetaManagedAgentsRedactedBlock object`

      Placeholder for content withheld by Anthropic model policy.

      - `type: "redacted"`

### Beta Managed Agents User Tool Confirmation Event

- `BetaManagedAgentsUserToolConfirmationEvent object`

  A tool confirmation event that approves or denies a pending tool execution.

  - `type: "user.tool_confirmation"`

  - `id: string`

    Unique identifier for this event.

  - `result: "allow" or "deny"`

    The confirmation result: 'allow' or 'deny'.

    - `"allow"`

    - `"deny"`

  - `tool_use_id: string`

    The id of the `agent.tool_use`, `agent.mcp_tool_use` or `agent.custom_tool_use` event this confirmation answers. That event has `evaluated_permission` `ask`. A `session.status_idle` [event's](https://platform.claude.com/docs/en/api/beta/sessions/events/list?sdk=http#beta_managed_agents_session_requires_action.event_ids) `stop_reason.event_ids` field can also list the id, but that event can come much later, or never.

  - `deny_message: optional string or null`

    Optional message providing context for a 'deny' decision. Only allowed when result is 'deny'.

    maxLength: 10000

  - `processed_at: optional string or null`

    Timestamp when the confirmation was processed.

    format: date-time

  - `session_thread_id: optional string or null`

    Set by the server to the subagent thread this confirmation was routed to. Omitted when it was routed to the primary thread.

### Beta Managed Agents User Tool Confirmation Event Params

- `BetaManagedAgentsUserToolConfirmationEventParams object`

  Parameters for confirming or denying a tool execution request.

  - `type: "user.tool_confirmation"`

  - `result: "allow" or "deny"`

    The confirmation result: 'allow' or 'deny'.

    - `"allow"`

    - `"deny"`

  - `tool_use_id: string`

    The id of the `agent.tool_use`, `agent.mcp_tool_use` or `agent.custom_tool_use` event this confirmation answers. That event has `evaluated_permission` `ask`. Answer as soon as it arrives. A `session.status_idle` [event's](https://platform.claude.com/docs/en/api/beta/sessions/events/list?sdk=http#beta_managed_agents_session_requires_action.event_ids) `stop_reason.event_ids` field can also list the id, but that event can come much later, or never.

    minLength: 1, maxLength: 128

  - `deny_message: optional string or null`

    Optional message providing context for a 'deny' decision. Only allowed when result is 'deny'.

    maxLength: 10000

### Beta Managed Agents User Tool Result Event Params

- `BetaManagedAgentsUserToolResultEventParams object`

  Parameters for providing the result of an agent-toolset tool execution. Only valid on `self_hosted` environments, where sandbox-routed tools are executed by the client rather than the server.

  - `type: "user.tool_result"`

  - `tool_use_id: string`

    The id of the `agent.tool_use` event this result corresponds to, which can be found in the last `session.status_idle` [event's](https://platform.claude.com/docs/en/api/beta/sessions/events/list?sdk=http#beta_managed_agents_session_requires_action.event_ids) `stop_reason.event_ids` field. If the session has `async_tools` enabled, the session may never enter the idle state, so watch for `agent.tool_use` events and not session status. Run a call only if its `evaluated_permission` is `allow`, or after a `user.tool_confirmation` allows it.

    minLength: 1, maxLength: 128

  - `content: optional array of BetaManagedAgentsTextBlock or BetaManagedAgentsImageBlock or BetaManagedAgentsDocumentBlock or BetaManagedAgentsSearchResultBlock`

    The result content returned by the tool.

    - `BetaManagedAgentsTextBlock object`

      Regular text content.

      - `type: "text"`

      - `text: string`

        The text content.

        minLength: 1

    - `BetaManagedAgentsImageBlock object`

      Image content specified directly as base64 data or as a reference via a URL.

      - `type: "image"`

      - `source: BetaManagedAgentsBase64ImageSource or BetaManagedAgentsURLImageSource or BetaManagedAgentsFileImageSource`

        The source of the image data.

        - `BetaManagedAgentsBase64ImageSource object`

          Base64-encoded image data.

          - `type: "base64"`

          - `data: string`

            Base64-encoded image data.

            minLength: 1

          - `media_type: string`

            MIME type of the image (e.g., "image/png", "image/jpeg", "image/gif", "image/webp").

            minLength: 1

        - `BetaManagedAgentsURLImageSource object`

          Image referenced by URL.

          - `type: "url"`

          - `url: string`

            URL of the image to fetch.

            minLength: 1

        - `BetaManagedAgentsFileImageSource object`

          Image referenced by file ID.

          - `type: "file"`

          - `file_id: string`

            ID of a previously uploaded file.

            minLength: 1

    - `BetaManagedAgentsDocumentBlock object`

      Document content, either specified directly as base64 data, as text, or as a reference via a URL.

      - `type: "document"`

      - `source: BetaManagedAgentsBase64DocumentSource or BetaManagedAgentsPlainTextDocumentSource or BetaManagedAgentsURLDocumentSource or BetaManagedAgentsFileDocumentSource`

        The source of the document data.

        - `BetaManagedAgentsBase64DocumentSource object`

          Base64-encoded document data.

          - `type: "base64"`

          - `data: string`

            Base64-encoded document data.

            minLength: 1

          - `media_type: string`

            MIME type of the document (e.g., "application/pdf").

            minLength: 1

        - `BetaManagedAgentsPlainTextDocumentSource object`

          Plain text document content.

          - `type: "text"`

          - `data: string`

            The plain text content.

            minLength: 1

          - `media_type: "text/plain"`

            MIME type of the text content. Must be "text/plain".

        - `BetaManagedAgentsURLDocumentSource object`

          Document referenced by URL.

          - `type: "url"`

          - `url: string`

            URL of the document to fetch.

            minLength: 1

        - `BetaManagedAgentsFileDocumentSource object`

          Document referenced by file ID.

          - `type: "file"`

          - `file_id: string`

            ID of a previously uploaded file.

            minLength: 1

      - `context: optional string or null`

        Additional context about the document for the model.

      - `title: optional string or null`

        The title of the document.

    - `BetaManagedAgentsSearchResultBlock object`

      A block containing a web search result.

      - `type: "search_result"`

      - `citations: BetaManagedAgentsSearchResultCitations`

        Citation settings for this search result.

        - `enabled: boolean`

          Whether citations are enabled for this search result.

      - `content: array of BetaManagedAgentsSearchResultContent`

        Array of text content blocks from the search result.

        - `type: "text"`

        - `text: string`

          The text content.

          minLength: 1

      - `source: string`

        The URL source of the search result.

        minLength: 1

      - `title: string`

        The title of the search result.

        minLength: 1

  - `is_error: optional boolean or null`

    Whether the tool execution resulted in an error.

### Beta Managed Agents Workflow Run Created Event

- `BetaManagedAgentsWorkflowRunCreatedEvent object`

  A workflow run was created. A workflow run is background work that the session's agent starts. Emitted once per run, before the run's other `workflow_run.*` events.

  - `type: "workflow_run.created"`

  - `id: string`

    Unique identifier for this event.

  - `description: string or null`

    Description that the agent gave the run, passed on as written, or `null` if it gave none.

  - `name: string`

    Name that the agent gave the run, passed on as written, or a name that the server assigned.

  - `phases: array of BetaManagedAgentsWorkflowRunPhase`

    The phases that the run's plan declares, in the plan's order. Can be empty.

    - `id: string`

      Unique identifier for the phase.

    - `description: string or null`

      Description that the agent gave the phase, passed on as written, or `null` if it gave none.

    - `name: string`

      Name that the agent gave the phase, passed on as written.

  - `processed_at: string`

    Timestamp when this event was processed.

    format: date-time

  - `workflow_run_id: string`

    Identifier of the run. The same value is on all of the run's `workflow_run.*` events.

### Beta Managed Agents Workflow Run Error Event

- `BetaManagedAgentsWorkflowRunErrorEvent object`

  A workflow run met an error, or an error kept a run from being created. A run that ends with a `result.type` of `error` emits this event before its `workflow_run.status_ended`, with the same `error`.

  - `type: "workflow_run.error"`

  - `id: string`

    Unique identifier for this event.

  - `error: BetaManagedAgentsWorkflowRunErrorObject`

    Why the run did not finish, or was not created.

    - `BetaManagedAgentsTimeoutWorkflowRunErrorObject object`

      The run reached its time limit.

      - `type: "timeout_error"`

      - `message: string`

        Short explanation written by the server. It never contains content from the run or its agents.

    - `BetaManagedAgentsProgramWorkflowRunErrorObject object`

      The plan, a program that the agent wrote, failed, or the server refused it.

      - `type: "program_error"`

      - `message: string`

        Short explanation written by the server. It never contains content from the run or its agents.

    - `BetaManagedAgentsUnknownWorkflowRunErrorObject object`

      A failure that has no type of its own.

      - `type: "unknown_error"`

      - `message: string`

        Short explanation written by the server. It never contains content from the run or its agents.

    - `BetaManagedAgentsThreadLimitWorkflowRunErrorObject object`

      The run exceeded the limit on the number of threads that a run can create.

      - `type: "thread_limit_error"`

      - `message: string`

        Short explanation written by the server. It never contains content from the run or its agents.

    - `BetaManagedAgentsMaxWorkflowRunsWorkflowRunErrorObject object`

      No run was created, because the session was at its limit of open workflow runs, which are runs that have not ended. Only `workflow_run.error` carries this type.

      - `type: "max_workflow_runs_error"`

      - `message: string`

        Short explanation written by the server. It never contains content from the run or its agents.

  - `processed_at: string`

    Timestamp when this event was processed.

    format: date-time

  - `workflow_run_id: string or null`

    Identifier of the run that met the error, or `null` when the error kept a run from being created.

### Beta Managed Agents Workflow Run Error Object

- `BetaManagedAgentsWorkflowRunErrorObject = BetaManagedAgentsTimeoutWorkflowRunErrorObject or BetaManagedAgentsProgramWorkflowRunErrorObject or BetaManagedAgentsUnknownWorkflowRunErrorObject or 2 more`

  Why a workflow run did not finish, or was not created. More types may be added. On `workflow_run.status_ended`, for a `type` you do not recognize, rely on the event's `result.type`.

  - `BetaManagedAgentsTimeoutWorkflowRunErrorObject object`

    The run reached its time limit.

    - `type: "timeout_error"`

    - `message: string`

      Short explanation written by the server. It never contains content from the run or its agents.

  - `BetaManagedAgentsProgramWorkflowRunErrorObject object`

    The plan, a program that the agent wrote, failed, or the server refused it.

    - `type: "program_error"`

    - `message: string`

      Short explanation written by the server. It never contains content from the run or its agents.

  - `BetaManagedAgentsUnknownWorkflowRunErrorObject object`

    A failure that has no type of its own.

    - `type: "unknown_error"`

    - `message: string`

      Short explanation written by the server. It never contains content from the run or its agents.

  - `BetaManagedAgentsThreadLimitWorkflowRunErrorObject object`

    The run exceeded the limit on the number of threads that a run can create.

    - `type: "thread_limit_error"`

    - `message: string`

      Short explanation written by the server. It never contains content from the run or its agents.

  - `BetaManagedAgentsMaxWorkflowRunsWorkflowRunErrorObject object`

    No run was created, because the session was at its limit of open workflow runs, which are runs that have not ended. Only `workflow_run.error` carries this type.

    - `type: "max_workflow_runs_error"`

    - `message: string`

      Short explanation written by the server. It never contains content from the run or its agents.

### Beta Managed Agents Workflow Run Phase

- `BetaManagedAgentsWorkflowRunPhase object`

  A phase that a workflow run's plan declares.

  - `id: string`

    Unique identifier for the phase.

  - `description: string or null`

    Description that the agent gave the phase, passed on as written, or `null` if it gave none.

  - `name: string`

    Name that the agent gave the phase, passed on as written.

### Beta Managed Agents Workflow Run Phase Ended Event

- `BetaManagedAgentsWorkflowRunPhaseEndedEvent object`

  A workflow run's plan left a phase, or the run's end closed it. Emitted once for every `workflow_run.phase_started` event, before the run's `workflow_run.status_ended` event. The event does not say whether the plan finished the phase's work, or why it left.

  - `type: "workflow_run.phase_ended"`

  - `id: string`

    Unique identifier for this event.

  - `phase_started_id: string`

    Identifier of the `workflow_run.phase_started` event that opened the phase.

  - `processed_at: string`

    Timestamp when this event was processed.

    format: date-time

  - `workflow_run_id: string`

    Identifier of the run. The same value is on all of the run's `workflow_run.*` events.

  - `workflow_run_phase_id: string`

    Identifier of the phase, as in `phases` on the run's `workflow_run.created` event.

### Beta Managed Agents Workflow Run Phase Started Event

- `BetaManagedAgentsWorkflowRunPhaseStartedEvent object`

  A workflow run's plan entered a phase.

  - `type: "workflow_run.phase_started"`

  - `id: string`

    Unique identifier for this event.

  - `processed_at: string`

    Timestamp when this event was processed.

    format: date-time

  - `workflow_run_id: string`

    Identifier of the run. The same value is on all of the run's `workflow_run.*` events.

  - `workflow_run_phase_id: string`

    Identifier of the phase, as in `phases` on the run's `workflow_run.created` event.

### Beta Managed Agents Workflow Run Result

- `BetaManagedAgentsWorkflowRunResult = BetaManagedAgentsWorkflowRunResultCompleted or BetaManagedAgentsWorkflowRunResultErrorObject or BetaManagedAgentsWorkflowRunResultStopped`

  How a workflow run ended.

  - `BetaManagedAgentsWorkflowRunResultCompleted object`

    The run's plan, a program that the agent wrote, finished. This does not say whether the work succeeded.

    - `type: "completed"`

  - `BetaManagedAgentsWorkflowRunResultErrorObject object`

    The run failed or reached its time limit.

    - `type: "error"`

    - `error: BetaManagedAgentsWorkflowRunErrorObject`

      Why the run did not finish.

      - `BetaManagedAgentsTimeoutWorkflowRunErrorObject object`

        The run reached its time limit.

        - `type: "timeout_error"`

        - `message: string`

          Short explanation written by the server. It never contains content from the run or its agents.

      - `BetaManagedAgentsProgramWorkflowRunErrorObject object`

        The plan, a program that the agent wrote, failed, or the server refused it.

        - `type: "program_error"`

        - `message: string`

          Short explanation written by the server. It never contains content from the run or its agents.

      - `BetaManagedAgentsUnknownWorkflowRunErrorObject object`

        A failure that has no type of its own.

        - `type: "unknown_error"`

        - `message: string`

          Short explanation written by the server. It never contains content from the run or its agents.

      - `BetaManagedAgentsThreadLimitWorkflowRunErrorObject object`

        The run exceeded the limit on the number of threads that a run can create.

        - `type: "thread_limit_error"`

        - `message: string`

          Short explanation written by the server. It never contains content from the run or its agents.

      - `BetaManagedAgentsMaxWorkflowRunsWorkflowRunErrorObject object`

        No run was created, because the session was at its limit of open workflow runs, which are runs that have not ended. Only `workflow_run.error` carries this type.

        - `type: "max_workflow_runs_error"`

        - `message: string`

          Short explanation written by the server. It never contains content from the run or its agents.

  - `BetaManagedAgentsWorkflowRunResultStopped object`

    The agent stopped the run.

    - `type: "stopped"`

### Beta Managed Agents Workflow Run Result Completed

- `BetaManagedAgentsWorkflowRunResultCompleted object`

  The run's plan, a program that the agent wrote, finished. This does not say whether the work succeeded.

  - `type: "completed"`

### Beta Managed Agents Workflow Run Result Error Object

- `BetaManagedAgentsWorkflowRunResultErrorObject object`

  The run failed or reached its time limit.

  - `type: "error"`

  - `error: BetaManagedAgentsWorkflowRunErrorObject`

    Why the run did not finish.

    - `BetaManagedAgentsTimeoutWorkflowRunErrorObject object`

      The run reached its time limit.

      - `type: "timeout_error"`

      - `message: string`

        Short explanation written by the server. It never contains content from the run or its agents.

    - `BetaManagedAgentsProgramWorkflowRunErrorObject object`

      The plan, a program that the agent wrote, failed, or the server refused it.

      - `type: "program_error"`

      - `message: string`

        Short explanation written by the server. It never contains content from the run or its agents.

    - `BetaManagedAgentsUnknownWorkflowRunErrorObject object`

      A failure that has no type of its own.

      - `type: "unknown_error"`

      - `message: string`

        Short explanation written by the server. It never contains content from the run or its agents.

    - `BetaManagedAgentsThreadLimitWorkflowRunErrorObject object`

      The run exceeded the limit on the number of threads that a run can create.

      - `type: "thread_limit_error"`

      - `message: string`

        Short explanation written by the server. It never contains content from the run or its agents.

    - `BetaManagedAgentsMaxWorkflowRunsWorkflowRunErrorObject object`

      No run was created, because the session was at its limit of open workflow runs, which are runs that have not ended. Only `workflow_run.error` carries this type.

      - `type: "max_workflow_runs_error"`

      - `message: string`

        Short explanation written by the server. It never contains content from the run or its agents.

### Beta Managed Agents Workflow Run Result Stopped

- `BetaManagedAgentsWorkflowRunResultStopped object`

  The agent stopped the run.

  - `type: "stopped"`

### Beta Managed Agents Workflow Run Status Ended Event

- `BetaManagedAgentsWorkflowRunStatusEndedEvent object`

  A workflow run ended. Emitted once per run, as the last of the run's `workflow_run.*` events.

  - `type: "workflow_run.status_ended"`

  - `id: string`

    Unique identifier for this event.

  - `processed_at: string`

    Timestamp when this event was processed.

    format: date-time

  - `result: BetaManagedAgentsWorkflowRunResult`

    How the run ended.

    - `BetaManagedAgentsWorkflowRunResultCompleted object`

      The run's plan, a program that the agent wrote, finished. This does not say whether the work succeeded.

      - `type: "completed"`

    - `BetaManagedAgentsWorkflowRunResultErrorObject object`

      The run failed or reached its time limit.

      - `type: "error"`

      - `error: BetaManagedAgentsWorkflowRunErrorObject`

        Why the run did not finish.

        - `BetaManagedAgentsTimeoutWorkflowRunErrorObject object`

          The run reached its time limit.

          - `type: "timeout_error"`

          - `message: string`

            Short explanation written by the server. It never contains content from the run or its agents.

        - `BetaManagedAgentsProgramWorkflowRunErrorObject object`

          The plan, a program that the agent wrote, failed, or the server refused it.

          - `type: "program_error"`

          - `message: string`

            Short explanation written by the server. It never contains content from the run or its agents.

        - `BetaManagedAgentsUnknownWorkflowRunErrorObject object`

          A failure that has no type of its own.

          - `type: "unknown_error"`

          - `message: string`

            Short explanation written by the server. It never contains content from the run or its agents.

        - `BetaManagedAgentsThreadLimitWorkflowRunErrorObject object`

          The run exceeded the limit on the number of threads that a run can create.

          - `type: "thread_limit_error"`

          - `message: string`

            Short explanation written by the server. It never contains content from the run or its agents.

        - `BetaManagedAgentsMaxWorkflowRunsWorkflowRunErrorObject object`

          No run was created, because the session was at its limit of open workflow runs, which are runs that have not ended. Only `workflow_run.error` carries this type.

          - `type: "max_workflow_runs_error"`

          - `message: string`

            Short explanation written by the server. It never contains content from the run or its agents.

    - `BetaManagedAgentsWorkflowRunResultStopped object`

      The agent stopped the run.

      - `type: "stopped"`

  - `workflow_run_id: string`

    Identifier of the run. The same value is on all of the run's `workflow_run.*` events.

### Beta Managed Agents Workflow Run Status Idle Event

- `BetaManagedAgentsWorkflowRunStatusIdleEvent object`

  A workflow run is idle. Emitted each time the run goes idle, whatever the cause. If the run ends while idle, no `workflow_run.status_running` comes between this event and its `workflow_run.status_ended`.

  - `type: "workflow_run.status_idle"`

  - `id: string`

    Unique identifier for this event.

  - `processed_at: string`

    Timestamp when this event was processed.

    format: date-time

  - `workflow_run_id: string`

    Identifier of the run. The same value is on all of the run's `workflow_run.*` events.

### Beta Managed Agents Workflow Run Status Running Event

- `BetaManagedAgentsWorkflowRunStatusRunningEvent object`

  A workflow run is running. Emitted when the run starts to execute, and each time it resumes after being idle. A run that starts idle emits `workflow_run.status_idle` first.

  - `type: "workflow_run.status_running"`

  - `id: string`

    Unique identifier for this event.

  - `processed_at: string`

    Timestamp when this event was processed.

    format: date-time

  - `workflow_run_id: string`

    Identifier of the run. The same value is on all of the run's `workflow_run.*` events.