---
title: Events
url: https://platform.claude.com/docs/en/api/beta/sessions/threads/events
---

# Events

See the [Amazon Bedrock version](/docs/en/api/http/beta/bedrock/sessions/threads/events.md) of this page.

## List Session Thread Events

**GET** `/v1/sessions/{session_id}/threads/{thread_id}/events`

List Session Thread Events

### Path parameters

- `session_id: string`

- `thread_id: string`

### Query parameters

- `limit: optional number`

  format: int32, maximum: 1000

- `page: optional string`

### Headers

- `"anthropic-version": optional string`

  The version of the Claude API you want to use.

  Read more about versioning and our version history [here](https://platform.claude.com/docs/en/api/versioning?sdk=http).

- `"anthropic-beta": optional array of AnthropicBeta`

  This endpoint is in beta: requests must send `managed-agents-2026-04-01` in this header.

  - `string`

  - `"computer-use-2024-10-22"`

  - `"computer-use-2025-01-24"`

  - `"output-128k-2025-02-19"`

  - `"mcp-client-2025-04-04"`

  - `"mcp-client-2025-11-20"`

  - `"dev-full-thinking-2025-05-14"`

  - `"interleaved-thinking-2025-05-14"`

  - `"code-execution-2025-05-22"`

  - `"context-1m-2025-08-07"`

  - `"context-management-2025-06-27"`

  - `"model-context-window-exceeded-2025-08-26"`

  - `"fast-mode-2026-02-01"`

  - `"output-300k-2026-03-24"`

  - `"user-profiles-2026-03-24"`

  - `"user-profiles-2026-08-18"`

  - `"user-profiles-2026-09-04"`

  - `"advisor-tool-2026-03-01"`

  - `"managed-agents-2026-04-01"`

  - `"dreaming-2026-04-21"`

  - `"thinking-token-count-2026-05-13"`

  - `"server-side-fallback-2026-06-01"`

  - `"server-side-fallback-2026-07-01"`

  - `"fallback-credit-2026-06-01"`

  - `"fallback-credit-2026-07-01"`

  - `"agent-memory-2026-07-22"`

  - `"mid-conversation-tool-changes-2026-07-01"`

  - `"compact-2026-01-12"`

  - `"computer-use-2025-11-24"`

  - `"mcp-tunnels-2026-06-22"`

  - `"structured-outputs-2025-11-13"`

  - `"task-budgets-2026-03-13"`

  - `"thinking-display-updates-2026-08-18"`

  - `"mid-conversation-output-config-2026-07-01"`

  - `"thinking-binding-controls-2026-08-01"`

  - `"mid-conversation-system-clear-at-2026-08-21"`

  - `"compact-2026-09-04"`

  - `"inline-tools-2026-09-15"`

  - `"mcp-client-2026-09-15"`

  - `"ce-plugins-2026-09-01"`

  - `"spend-limit-reads-2026-09-26"`

  - `"telemetry-destinations-2026-08-11"`

  - `"webhooks-2026-10-07"`

  - `"admin-user-sign-out-2026-10-08"`

  - `"message-threads-2026-08-12"`

  - `"analytics-usage-cost-2026-08-24"`

  - `"experimental-claude-tag-2026-10-21"`

  - `"admin-ip-allowlist-2026-10-22"`

  - `"ce-claude-code-managed-settings-2026-10-06"`

  - `"ce-connectors-2026-09-16"`

  - `"ce-project-tags-2026-10-09"`

  - `"efs-2026-10-01"`

  - `"google-managed-data-controls-2026-09-01"`

  - `"mcp-client-2026-11-21"`

  - `"platform-efs-attestation-2026-11-05"`

  - `"resumption-2026-10-08"`

  - `"thinking-display-titles-2026-12-01"`

  - `"user-profiles-billing-2026-10-01"`

- `"anthropic-workspace-id": optional string`

  Optional header to select the Workspace for this request. The value is a Workspace ID (for example, `wrkspc_011CZkZaBF1tNoB5wlCeusgy`).

  Only needed for credentials that can act on more than one Workspace. A credential that belongs to a specific Workspace may omit it; if sent, it must match that Workspace.

### Returns

- `data: optional array of BetaManagedAgentsSessionEvent`

  Events for the thread, ordered by `processed_at`.

  - `BetaManagedAgentsUserMessageEvent object`

    A user message event in the session conversation.

    - `type: "user.message"`

    - `id: string`

      Unique identifier for this event.

    - `content: array of BetaManagedAgentsTextBlock or BetaManagedAgentsImageBlock or BetaManagedAgentsDocumentBlock or BetaManagedAgentsRedactedBlock`

      Array of content blocks comprising the user message.

      - `BetaManagedAgentsTextBlock object`

        Regular text content.

        - `type: "text"`

        - `text: string`

          The text content.

          minLength: 1

      - `BetaManagedAgentsImageBlock object`

        Image content specified directly as base64 data or as a reference via a URL.

        - `type: "image"`

        - `source: BetaManagedAgentsBase64ImageSource or BetaManagedAgentsURLImageSource or BetaManagedAgentsFileImageSource`

          The source of the image data.

          - `BetaManagedAgentsBase64ImageSource object`

            Base64-encoded image data.

            - `type: "base64"`

            - `data: string`

              Base64-encoded image data.

              minLength: 1

            - `media_type: string`

              MIME type of the image (e.g., "image/png", "image/jpeg", "image/gif", "image/webp").

              minLength: 1

          - `BetaManagedAgentsURLImageSource object`

            Image referenced by URL.

            - `type: "url"`

            - `url: string`

              URL of the image to fetch.

              minLength: 1

          - `BetaManagedAgentsFileImageSource object`

            Image referenced by file ID.

            - `type: "file"`

            - `file_id: string`

              ID of a previously uploaded file.

              minLength: 1

      - `BetaManagedAgentsDocumentBlock object`

        Document content, either specified directly as base64 data, as text, or as a reference via a URL.

        - `type: "document"`

        - `source: BetaManagedAgentsBase64DocumentSource or BetaManagedAgentsPlainTextDocumentSource or BetaManagedAgentsURLDocumentSource or BetaManagedAgentsFileDocumentSource`

          The source of the document data.

          - `BetaManagedAgentsBase64DocumentSource object`

            Base64-encoded document data.

            - `type: "base64"`

            - `data: string`

              Base64-encoded document data.

              minLength: 1

            - `media_type: string`

              MIME type of the document (e.g., "application/pdf").

              minLength: 1

          - `BetaManagedAgentsPlainTextDocumentSource object`

            Plain text document content.

            - `type: "text"`

            - `data: string`

              The plain text content.

              minLength: 1

            - `media_type: "text/plain"`

              MIME type of the text content. Must be "text/plain".

          - `BetaManagedAgentsURLDocumentSource object`

            Document referenced by URL.

            - `type: "url"`

            - `url: string`

              URL of the document to fetch.

              minLength: 1

          - `BetaManagedAgentsFileDocumentSource object`

            Document referenced by file ID.

            - `type: "file"`

            - `file_id: string`

              ID of a previously uploaded file.

              minLength: 1

        - `context: optional string or null`

          Additional context about the document for the model.

        - `title: optional string or null`

          The title of the document.

      - `BetaManagedAgentsRedactedBlock object`

        Placeholder for content withheld by Anthropic model policy.

        - `type: "redacted"`

    - `processed_at: optional string or null`

      Timestamp when the agent finished processing this message.

      format: date-time

  - `BetaManagedAgentsUserInterruptEvent object`

    An interrupt event that pauses agent execution and returns control to the user.

    - `type: "user.interrupt"`

    - `id: string`

      Unique identifier for this event.

    - `processed_at: optional string or null`

      Timestamp when the interrupt was processed.

      format: date-time

    - `session_thread_id: optional string or null`

      If absent, interrupts every non-archived thread in a multiagent session (or the primary alone in a single-agent session). If present, interrupts only the named thread.

  - `BetaManagedAgentsUserToolConfirmationEvent object`

    A tool confirmation event that approves or denies a pending tool execution.

    - `type: "user.tool_confirmation"`

    - `id: string`

      Unique identifier for this event.

    - `result: "allow" or "deny"`

      The confirmation result: 'allow' or 'deny'.

      - `"allow"`

      - `"deny"`

    - `tool_use_id: string`

      The id of the `agent.tool_use`, `agent.mcp_tool_use` or `agent.custom_tool_use` event this confirmation answers. That event has `evaluated_permission` `ask`. A `session.status_idle` [event's](https://platform.claude.com/docs/en/api/beta/sessions/events/list?sdk=http#beta_managed_agents_session_requires_action.event_ids) `stop_reason.event_ids` field can also list the id, but that event can come much later, or never.

    - `deny_message: optional string or null`

      Optional message providing context for a 'deny' decision. Only allowed when result is 'deny'.

      maxLength: 10000

    - `processed_at: optional string or null`

      Timestamp when the confirmation was processed.

      format: date-time

    - `session_thread_id: optional string or null`

      Set by the server to the subagent thread this confirmation was routed to. Omitted when it was routed to the primary thread.

  - `BetaManagedAgentsUserCustomToolResultEvent object`

    Event sent by the client providing the result of a custom tool execution.

    - `type: "user.custom_tool_result"`

    - `id: string`

      Unique identifier for this event.

    - `custom_tool_use_id: string`

      The id of the `agent.custom_tool_use` event this result corresponds to. A `session.status_idle` [event's](https://platform.claude.com/docs/en/api/beta/sessions/events/list?sdk=http#beta_managed_agents_session_requires_action.event_ids) `stop_reason.event_ids` field can also list the id, but that event can come much later, or never.

    - `content: optional array of BetaManagedAgentsTextBlock or BetaManagedAgentsImageBlock or BetaManagedAgentsDocumentBlock or BetaManagedAgentsSearchResultBlock`

      The result content returned by the tool.

      - `BetaManagedAgentsTextBlock object`

        Regular text content.

      - `BetaManagedAgentsImageBlock object`

        Image content specified directly as base64 data or as a reference via a URL.

      - `BetaManagedAgentsDocumentBlock object`

        Document content, either specified directly as base64 data, as text, or as a reference via a URL.

      - `BetaManagedAgentsSearchResultBlock object`

        A block containing a web search result.

        - `type: "search_result"`

        - `citations: BetaManagedAgentsSearchResultCitations`

          Citation settings for this search result.

          - `enabled: boolean`

            Whether citations are enabled for this search result.

        - `content: array of BetaManagedAgentsSearchResultContent`

          Array of text content blocks from the search result.

          - `type: "text"`

          - `text: string`

            The text content.

            minLength: 1

        - `source: string`

          The URL source of the search result.

          minLength: 1

        - `title: string`

          The title of the search result.

          minLength: 1

    - `is_error: optional boolean or null`

      Whether the tool execution resulted in an error.

    - `processed_at: optional string or null`

      Timestamp when this result was processed.

      format: date-time

    - `session_thread_id: optional string or null`

      Set by the server to the subagent thread this result was routed to. Omitted when it was routed to the primary thread.

  - `BetaManagedAgentsAgentCustomToolUseEvent object`

    Event emitted when the agent calls a custom tool. When `evaluated_permission` is present, act on it as soon as this event arrives, without waiting for `session.status_idle`: on `allow`, run the tool and send `user.custom_tool_result`; on `ask`, send `user.tool_confirmation`; on `deny`, do not run the tool. The session stays `running` while it has other work to do, so an idle event for this call can come much later, or never. When `evaluated_permission` is absent, no decision is shown and the server may have refused the call: run it only once a `session.status_idle` lists its id in `stop_reason.event_ids`, even if that takes a long time or never happens. In either case, the server can close a call before the client answers it, for example at an interrupt: a result for this event's id that the client did not send then appears on the thread that made the call. The call is then over: do not start the tool, stop it if it is running, and send nothing more for this id.

    - `type: "agent.custom_tool_use"`

    - `id: string`

      Unique identifier for this event.

    - `input: map[unknown]`

      Input parameters for the tool call.

    - `name: string`

      Name of the custom tool being called.

    - `processed_at: string`

      Timestamp when this tool use was processed.

      format: date-time

    - `evaluated_permission: optional BetaManagedAgentsAgentEvaluatedPermission`

      The server's permission decision for this call. allow: the call waits for the client to run the tool and send `user.custom_tool_result`. ask: the call waits for a `user.tool_confirmation` naming this event's id; if the client allows the call, it then runs the tool and sends `user.custom_tool_result` for the same id, and no new `agent.custom_tool_use` event comes for it. deny: the call is not for the client to run; the server closes it with an error result itself, and any result the client sends for this id has no effect. Can be absent, for example on events recorded before custom tools carried a permission policy. An absent value is not a decision, and the server may have refused the call: run such a call only once a `session.status_idle` lists its id in `stop_reason.event_ids`. If `evaluated_permission` is present, do not wait for an idle event.

      - `"allow"`

      - `"ask"`

      - `"deny"`

    - `evaluation: optional BetaManagedAgentsAgentToolEvaluation`

      Which resolved permission_policy produced evaluated_permission: always_allow, always_ask, or auto (with the server's per-invocation judgement). Absent when evaluated_permission is absent, and when the server refused the call before any policy applied (for example, the tool was removed from the session); such a refusal has evaluated_permission deny.

      - `BetaManagedAgentsAgentToolEvaluationAlwaysAllow object`

        The resolved permission_policy was always_allow; accompanies evaluated_permission "allow".

        - `type: "always_allow"`

      - `BetaManagedAgentsAgentToolEvaluationAlwaysAsk object`

        The resolved permission_policy was always_ask; accompanies evaluated_permission "ask".

        - `type: "always_ask"`

      - `BetaManagedAgentsAgentToolEvaluationAuto object`

        The resolved permission_policy was auto: the server judged this invocation individually.

        - `type: "auto"`

        - `evaluated_permission: BetaManagedAgentsAgentAutoEvaluatedPermission`

          The server's judgement for this invocation.

          - `BetaManagedAgentsAgentAutoEvaluatedPermissionAllow object`

            The server judged the invocation safe to execute without client approval.

            - `type: "allow"`

          - `BetaManagedAgentsAgentAutoEvaluatedPermissionAsk object`

            The server reached no judgement; the invocation is held for client approval.

            - `type: "ask"`

            - `reason_code: string`

              The judgement's grounds in registry-bound terms, for client branching and audit rather than end-user display. Open registry; currently "indeterminate" (no judgement was reached). Clients must tolerate values outside this set.

              maxLength: 64

          - `BetaManagedAgentsAgentAutoEvaluatedPermissionDeny object`

            The server judged the invocation high-risk, or reached no judgement and did not hold it for client approval (for example, because the organization is out of credits or has reached a spend limit): it is not executed, and an error tool result is appended in its place.

            - `type: "deny"`

            - `reason_code: string`

              The judgement's grounds in registry-bound terms. Open registry; currently "high_risk" (judged high-risk; the call does not run) and "indeterminate" (no judgement was reached; the call does not run). Clients must tolerate values outside this set.

              maxLength: 64

    - `session_thread_id: optional string or null`

      When set, this event was cross-posted from a subagent's thread to surface its custom tool use on the primary thread's stream. Empty on the thread's own events. Informational only: the server routes the matching `user.custom_tool_result` by `custom_tool_use_id`, so clients do not send it back.

  - `BetaManagedAgentsAgentMessageEvent object`

    An agent response event in the session conversation.

    - `type: "agent.message"`

    - `id: string`

      Unique identifier for this event.

    - `content: array of BetaManagedAgentsTextBlock or BetaManagedAgentsRedactedBlock`

      Array of text blocks comprising the agent response.

      - `BetaManagedAgentsTextBlock object`

        Regular text content.

      - `BetaManagedAgentsRedactedBlock object`

        Placeholder for content withheld by Anthropic model policy.

    - `processed_at: string`

      Timestamp when this response was generated.

      format: date-time

  - `BetaManagedAgentsAgentThinkingEvent object`

    Indicates the agent is making forward progress via extended thinking. A progress signal, not a content carrier.

    - `type: "agent.thinking"`

    - `id: string`

      Unique identifier for this event.

    - `processed_at: string`

      Timestamp when this thinking was produced.

      format: date-time

  - `BetaManagedAgentsAgentMCPToolUseEvent object`

    Event emitted when the agent invokes a tool provided by an MCP server.

    - `type: "agent.mcp_tool_use"`

    - `id: string`

      Unique identifier for this event.

    - `input: map[unknown]`

      Input parameters for the tool call.

    - `mcp_server_name: string`

      Name of the MCP server providing the tool.

    - `name: string`

      Name of the MCP tool being used.

    - `processed_at: string`

      Timestamp when this event was processed.

      format: date-time

    - `evaluated_permission: optional BetaManagedAgentsAgentEvaluatedPermission`

      The evaluated permission policy for this tool invocation.

    - `evaluation: optional BetaManagedAgentsAgentToolEvaluation`

      Which resolved permission_policy produced evaluated_permission: always_allow, always_ask, or auto (with the server's per-invocation judgement). Absent only when the server refused the call before any policy applied (for example, the named tool is not enabled in the session); such a refusal has evaluated_permission deny. An event recorded before this field existed reads as the arm its evaluated_permission implies (always_allow for allow, always_ask for ask).

    - `session_thread_id: optional string or null`

      When set, this event was cross-posted from a subagent's thread to surface its permission request on the primary thread's stream. Empty on the thread's own events. Informational only: the server routes the matching `user.tool_confirmation` by `tool_use_id`, so clients do not send it back.

  - `BetaManagedAgentsAgentMCPToolResultEvent object`

    Event representing the result of an MCP tool execution.

    - `type: "agent.mcp_tool_result"`

    - `id: string`

      Unique identifier for this event.

    - `mcp_tool_use_id: string`

      The id of the `agent.mcp_tool_use` event this result corresponds to.

    - `processed_at: string`

      Timestamp when this event was processed.

      format: date-time

    - `content: optional array of BetaManagedAgentsTextBlock or BetaManagedAgentsImageBlock or BetaManagedAgentsDocumentBlock or BetaManagedAgentsSearchResultBlock`

      The result content returned by the tool.

      - `BetaManagedAgentsTextBlock object`

        Regular text content.

      - `BetaManagedAgentsImageBlock object`

        Image content specified directly as base64 data or as a reference via a URL.

      - `BetaManagedAgentsDocumentBlock object`

        Document content, either specified directly as base64 data, as text, or as a reference via a URL.

      - `BetaManagedAgentsSearchResultBlock object`

        A block containing a web search result.

    - `is_error: optional boolean or null`

      Whether the tool execution resulted in an error.

  - `BetaManagedAgentsAgentToolUseEvent object`

    Event emitted when the agent invokes a built-in agent tool.

    - `type: "agent.tool_use"`

    - `id: string`

      Unique identifier for this event.

    - `input: map[unknown]`

      Input parameters for the tool call.

    - `name: string`

      Name of the agent tool being used.

    - `processed_at: string`

      Timestamp when this event was processed.

      format: date-time

    - `evaluated_permission: optional BetaManagedAgentsAgentEvaluatedPermission`

      The evaluated permission policy for this tool invocation.

    - `evaluation: optional BetaManagedAgentsAgentToolEvaluation`

      Which resolved permission_policy produced evaluated_permission: always_allow, always_ask, or auto (with the server's per-invocation judgement). Absent only when the server refused the call before any policy applied (for example, the named tool is not enabled in the session); such a refusal has evaluated_permission deny. An event recorded before this field existed reads as the arm its evaluated_permission implies (always_allow for allow, always_ask for ask).

    - `session_thread_id: optional string or null`

      When set, this event was cross-posted from a subagent's thread to surface its permission request on the primary thread's stream. Empty on the thread's own events. Informational only: the server routes the matching `user.tool_confirmation` or `user.tool_result` by `tool_use_id`, so clients do not send it back.

  - `BetaManagedAgentsAgentToolResultEvent object`

    Event representing the result of an agent tool execution.

    - `type: "agent.tool_result"`

    - `id: string`

      Unique identifier for this event.

    - `processed_at: string`

      Timestamp when this event was processed.

      format: date-time

    - `tool_use_id: string`

      The id of the `agent.tool_use` event this result corresponds to.

    - `content: optional array of BetaManagedAgentsTextBlock or BetaManagedAgentsImageBlock or BetaManagedAgentsDocumentBlock or BetaManagedAgentsSearchResultBlock`

      The result content returned by the tool.

      - `BetaManagedAgentsTextBlock object`

        Regular text content.

      - `BetaManagedAgentsImageBlock object`

        Image content specified directly as base64 data or as a reference via a URL.

      - `BetaManagedAgentsDocumentBlock object`

        Document content, either specified directly as base64 data, as text, or as a reference via a URL.

      - `BetaManagedAgentsSearchResultBlock object`

        A block containing a web search result.

    - `is_error: optional boolean or null`

      Whether the tool execution resulted in an error.

  - `BetaManagedAgentsAgentThreadMessageReceivedEvent object`

    Delivery event written to the target thread's input stream when an agent-to-agent message arrives.

    - `type: "agent.thread_message_received"`

    - `id: string`

      Unique identifier for this event.

    - `content: array of BetaManagedAgentsTextBlock or BetaManagedAgentsImageBlock or BetaManagedAgentsDocumentBlock or BetaManagedAgentsRedactedBlock`

      Message content blocks.

      - `BetaManagedAgentsTextBlock object`

        Regular text content.

      - `BetaManagedAgentsImageBlock object`

        Image content specified directly as base64 data or as a reference via a URL.

      - `BetaManagedAgentsDocumentBlock object`

        Document content, either specified directly as base64 data, as text, or as a reference via a URL.

      - `BetaManagedAgentsRedactedBlock object`

        Placeholder for content withheld by Anthropic model policy.

    - `from_session_thread_id: string`

      Public `sthr_` ID of the thread that sent the message.

    - `processed_at: string`

      Timestamp when the message was received.

      format: date-time

    - `from_agent_name: optional string or null`

      Name of the callable agent this message came from. Absent when received from the primary agent.

  - `BetaManagedAgentsAgentThreadMessageSentEvent object`

    Observability event emitted to the sender's output stream when an agent-to-agent message is sent.

    - `type: "agent.thread_message_sent"`

    - `id: string`

      Unique identifier for this event.

    - `content: array of BetaManagedAgentsTextBlock or BetaManagedAgentsImageBlock or BetaManagedAgentsDocumentBlock or BetaManagedAgentsRedactedBlock`

      Message content blocks.

      - `BetaManagedAgentsTextBlock object`

        Regular text content.

      - `BetaManagedAgentsImageBlock object`

        Image content specified directly as base64 data or as a reference via a URL.

      - `BetaManagedAgentsDocumentBlock object`

        Document content, either specified directly as base64 data, as text, or as a reference via a URL.

      - `BetaManagedAgentsRedactedBlock object`

        Placeholder for content withheld by Anthropic model policy.

    - `processed_at: string`

      Timestamp when the message was sent.

      format: date-time

    - `to_session_thread_id: string`

      Public `sthr_` ID of the thread the message was sent to.

    - `to_agent_name: optional string or null`

      Name of the callable agent this message was sent to. Absent when sent to the primary agent.

  - `BetaManagedAgentsAgentThreadContextCompactedEvent object`

    Indicates that context compaction (summarization) occurred during the session.

    - `type: "agent.thread_context_compacted"`

    - `id: string`

      Unique identifier for this event.

    - `processed_at: string`

      Timestamp when compaction was processed.

      format: date-time

  - `BetaManagedAgentsSessionErrorEvent object`

    An error event indicating a problem occurred during session execution.

    - `type: "session.error"`

    - `id: string`

      Unique identifier for this event.

    - `error: BetaManagedAgentsUnknownErrorObject or BetaManagedAgentsModelOverloadedErrorObject or BetaManagedAgentsModelRateLimitedErrorObject or 17 more`

      - `BetaManagedAgentsUnknownErrorObject object`

        An unknown or unexpected error occurred during session execution. A fallback variant; clients that don't recognize a new error code can match on `retry_status` and `message` alone.

        - `type: "unknown_error"`

        - `message: string`

          Human-readable error description.

        - `retry_status: BetaManagedAgentsRetryStatusRetrying or BetaManagedAgentsRetryStatusExhausted or BetaManagedAgentsRetryStatusTerminal`

          What the client should do next.

          - `BetaManagedAgentsRetryStatusRetrying object`

            The server is retrying automatically. Client should wait; the same error type may fire again as retrying, then once as exhausted when the retry budget runs out.

            - `type: "retrying"`

          - `BetaManagedAgentsRetryStatusExhausted object`

            This turn is dead and the session returns to idle. Client may send a new prompt. User messages that the agent has not yet read stay queued for a later turn. If the session has `async_tools` enabled, it can stay `running` with no time limit. The client can send a new prompt before it goes idle, which can end open tool calls. It can also go idle with `requires_action` if a tool call still waits on the client.

            - `type: "exhausted"`

          - `BetaManagedAgentsRetryStatusTerminal object`

            The session encountered a terminal error and will transition to `terminated` state.

            - `type: "terminal"`

      - `BetaManagedAgentsModelOverloadedErrorObject object`

        The model is currently overloaded. Emitted after automatic retries are exhausted.

        - `type: "model_overloaded_error"`

        - `message: string`

          Human-readable error description.

        - `retry_status: BetaManagedAgentsRetryStatusRetrying or BetaManagedAgentsRetryStatusExhausted or BetaManagedAgentsRetryStatusTerminal`

          What the client should do next.

          - `BetaManagedAgentsRetryStatusRetrying object`

            The server is retrying automatically. Client should wait; the same error type may fire again as retrying, then once as exhausted when the retry budget runs out.

          - `BetaManagedAgentsRetryStatusExhausted object`

            This turn is dead and the session returns to idle. Client may send a new prompt. User messages that the agent has not yet read stay queued for a later turn. If the session has `async_tools` enabled, it can stay `running` with no time limit. The client can send a new prompt before it goes idle, which can end open tool calls. It can also go idle with `requires_action` if a tool call still waits on the client.

          - `BetaManagedAgentsRetryStatusTerminal object`

            The session encountered a terminal error and will transition to `terminated` state.

      - `BetaManagedAgentsModelRateLimitedErrorObject object`

        The model request was rate-limited.

        - `type: "model_rate_limited_error"`

        - `message: string`

          Human-readable error description.

        - `retry_status: BetaManagedAgentsRetryStatusRetrying or BetaManagedAgentsRetryStatusExhausted or BetaManagedAgentsRetryStatusTerminal`

          What the client should do next.

          - `BetaManagedAgentsRetryStatusRetrying object`

            The server is retrying automatically. Client should wait; the same error type may fire again as retrying, then once as exhausted when the retry budget runs out.

          - `BetaManagedAgentsRetryStatusExhausted object`

            This turn is dead and the session returns to idle. Client may send a new prompt. User messages that the agent has not yet read stay queued for a later turn. If the session has `async_tools` enabled, it can stay `running` with no time limit. The client can send a new prompt before it goes idle, which can end open tool calls. It can also go idle with `requires_action` if a tool call still waits on the client.

          - `BetaManagedAgentsRetryStatusTerminal object`

            The session encountered a terminal error and will transition to `terminated` state.

      - `BetaManagedAgentsModelRequestFailedErrorObject object`

        A model request failed for a reason other than overload or rate-limiting.

        - `type: "model_request_failed_error"`

        - `message: string`

          Human-readable error description.

        - `retry_status: BetaManagedAgentsRetryStatusRetrying or BetaManagedAgentsRetryStatusExhausted or BetaManagedAgentsRetryStatusTerminal`

          What the client should do next.

          - `BetaManagedAgentsRetryStatusRetrying object`

            The server is retrying automatically. Client should wait; the same error type may fire again as retrying, then once as exhausted when the retry budget runs out.

          - `BetaManagedAgentsRetryStatusExhausted object`

            This turn is dead and the session returns to idle. Client may send a new prompt. User messages that the agent has not yet read stay queued for a later turn. If the session has `async_tools` enabled, it can stay `running` with no time limit. The client can send a new prompt before it goes idle, which can end open tool calls. It can also go idle with `requires_action` if a tool call still waits on the client.

          - `BetaManagedAgentsRetryStatusTerminal object`

            The session encountered a terminal error and will transition to `terminated` state.

      - `BetaManagedAgentsMCPConnectionFailedErrorObject object`

        Failed to connect to an MCP server.

        - `type: "mcp_connection_failed_error"`

        - `mcp_server_name: string`

          Name of the MCP server that failed to connect.

        - `message: string`

          Human-readable error description.

        - `retry_status: BetaManagedAgentsRetryStatusRetrying or BetaManagedAgentsRetryStatusExhausted or BetaManagedAgentsRetryStatusTerminal`

          What the client should do next.

          - `BetaManagedAgentsRetryStatusRetrying object`

            The server is retrying automatically. Client should wait; the same error type may fire again as retrying, then once as exhausted when the retry budget runs out.

          - `BetaManagedAgentsRetryStatusExhausted object`

            This turn is dead and the session returns to idle. Client may send a new prompt. User messages that the agent has not yet read stay queued for a later turn. If the session has `async_tools` enabled, it can stay `running` with no time limit. The client can send a new prompt before it goes idle, which can end open tool calls. It can also go idle with `requires_action` if a tool call still waits on the client.

          - `BetaManagedAgentsRetryStatusTerminal object`

            The session encountered a terminal error and will transition to `terminated` state.

      - `BetaManagedAgentsMCPAuthenticationFailedErrorObject object`

        Authentication to an MCP server failed.

        - `type: "mcp_authentication_failed_error"`

        - `mcp_server_name: string`

          Name of the MCP server that failed authentication.

        - `message: string`

          Human-readable error description.

        - `retry_status: BetaManagedAgentsRetryStatusRetrying or BetaManagedAgentsRetryStatusExhausted or BetaManagedAgentsRetryStatusTerminal`

          What the client should do next.

          - `BetaManagedAgentsRetryStatusRetrying object`

            The server is retrying automatically. Client should wait; the same error type may fire again as retrying, then once as exhausted when the retry budget runs out.

          - `BetaManagedAgentsRetryStatusExhausted object`

            This turn is dead and the session returns to idle. Client may send a new prompt. User messages that the agent has not yet read stay queued for a later turn. If the session has `async_tools` enabled, it can stay `running` with no time limit. The client can send a new prompt before it goes idle, which can end open tool calls. It can also go idle with `requires_action` if a tool call still waits on the client.

          - `BetaManagedAgentsRetryStatusTerminal object`

            The session encountered a terminal error and will transition to `terminated` state.

      - `BetaManagedAgentsBillingErrorObject object`

        The caller's organization or workspace cannot make model requests — out of credits or spend limit reached. Retrying with the same credentials will not succeed; the caller must resolve the billing state.

        - `type: "billing_error"`

        - `message: string`

          Human-readable error description.

        - `retry_status: BetaManagedAgentsRetryStatusRetrying or BetaManagedAgentsRetryStatusExhausted or BetaManagedAgentsRetryStatusTerminal`

          What the client should do next.

          - `BetaManagedAgentsRetryStatusRetrying object`

            The server is retrying automatically. Client should wait; the same error type may fire again as retrying, then once as exhausted when the retry budget runs out.

          - `BetaManagedAgentsRetryStatusExhausted object`

            This turn is dead and the session returns to idle. Client may send a new prompt. User messages that the agent has not yet read stay queued for a later turn. If the session has `async_tools` enabled, it can stay `running` with no time limit. The client can send a new prompt before it goes idle, which can end open tool calls. It can also go idle with `requires_action` if a tool call still waits on the client.

          - `BetaManagedAgentsRetryStatusTerminal object`

            The session encountered a terminal error and will transition to `terminated` state.

      - `BetaManagedAgentsCredentialHostUnreachableErrorObject object`

        An `environment_variable` credential's `auth.networking.allowed_hosts` includes a host the environment's network policy does not permit.

        - `type: "credential_host_unreachable_error"`

        - `credential_id: string`

          ID of the affected credential.

        - `message: string`

          Human-readable error description.

        - `retry_status: BetaManagedAgentsRetryStatusRetrying or BetaManagedAgentsRetryStatusExhausted or BetaManagedAgentsRetryStatusTerminal`

          What the client should do next.

          - `BetaManagedAgentsRetryStatusRetrying object`

            The server is retrying automatically. Client should wait; the same error type may fire again as retrying, then once as exhausted when the retry budget runs out.

          - `BetaManagedAgentsRetryStatusExhausted object`

            This turn is dead and the session returns to idle. Client may send a new prompt. User messages that the agent has not yet read stay queued for a later turn. If the session has `async_tools` enabled, it can stay `running` with no time limit. The client can send a new prompt before it goes idle, which can end open tool calls. It can also go idle with `requires_action` if a tool call still waits on the client.

          - `BetaManagedAgentsRetryStatusTerminal object`

            The session encountered a terminal error and will transition to `terminated` state.

        - `vault_id: string`

          ID of the vault containing the affected credential.

      - `BetaManagedAgentsToolUseLimitReachedErrorObject object`

        The turn stopped at one of two limits on tool use, not because a request failed. One limit is on tool-use rounds (one model response that calls tools, plus running those tools, is one round). The other is on model responses in a row that each request a single tool call and are cut off by the model's output or context limit before the call is complete. None of those calls runs. `message` states the limit that applied. The thread goes idle with `stop_reason: retries_exhausted` (a child thread then terminates); the next `user.message` starts a new turn. If the session has `async_tools` enabled, the thread can stay `running` first. It can also go idle with `requires_action`, without terminating, if a tool call still waits on the client.

        - `type: "tool_use_limit_reached_error"`

        - `message: string`

          Human-readable error description.

        - `retry_status: BetaManagedAgentsRetryStatusRetrying or BetaManagedAgentsRetryStatusExhausted or BetaManagedAgentsRetryStatusTerminal`

          What the client should do next.

          - `BetaManagedAgentsRetryStatusRetrying object`

            The server is retrying automatically. Client should wait; the same error type may fire again as retrying, then once as exhausted when the retry budget runs out.

          - `BetaManagedAgentsRetryStatusExhausted object`

            This turn is dead and the session returns to idle. Client may send a new prompt. User messages that the agent has not yet read stay queued for a later turn. If the session has `async_tools` enabled, it can stay `running` with no time limit. The client can send a new prompt before it goes idle, which can end open tool calls. It can also go idle with `requires_action` if a tool call still waits on the client.

          - `BetaManagedAgentsRetryStatusTerminal object`

            The session encountered a terminal error and will transition to `terminated` state.

      - `BetaManagedAgentsCompactionLimitReachedErrorObject object`

        The turn stopped because the context was compacted the maximum number of times in a row without the model producing a message or a tool call, not because a request failed. The thread goes idle with `stop_reason: retries_exhausted` (a child thread then terminates); the next `user.message` starts a new turn. If the session has `async_tools` enabled, the thread can stay `running` first. It can also go idle with `requires_action`, without terminating, if a tool call still waits on the client.

        - `type: "compaction_limit_reached_error"`

        - `message: string`

          Human-readable error description.

        - `retry_status: BetaManagedAgentsRetryStatusRetrying or BetaManagedAgentsRetryStatusExhausted or BetaManagedAgentsRetryStatusTerminal`

          What the client should do next.

          - `BetaManagedAgentsRetryStatusRetrying object`

            The server is retrying automatically. Client should wait; the same error type may fire again as retrying, then once as exhausted when the retry budget runs out.

          - `BetaManagedAgentsRetryStatusExhausted object`

            This turn is dead and the session returns to idle. Client may send a new prompt. User messages that the agent has not yet read stay queued for a later turn. If the session has `async_tools` enabled, it can stay `running` with no time limit. The client can send a new prompt before it goes idle, which can end open tool calls. It can also go idle with `requires_action` if a tool call still waits on the client.

          - `BetaManagedAgentsRetryStatusTerminal object`

            The session encountered a terminal error and will transition to `terminated` state.

      - `BetaManagedAgentsRepositoryAuthenticationErrorObject object`

        The repository host rejected the credentials, or required credentials and received none.

        - `type: "repository_authentication_error"`

        - `message: string`

          Human-readable error description.

        - `repository_url: string or null`

          URL of the repository that could not be cloned. Null when it could not be identified.

        - `retry_status: BetaManagedAgentsRetryStatusRetrying or BetaManagedAgentsRetryStatusExhausted or BetaManagedAgentsRetryStatusTerminal`

          What the client should do next. Always `retrying`: the session keeps running without the repository.

          - `BetaManagedAgentsRetryStatusRetrying object`

            The server is retrying automatically. Client should wait; the same error type may fire again as retrying, then once as exhausted when the retry budget runs out.

          - `BetaManagedAgentsRetryStatusExhausted object`

            This turn is dead and the session returns to idle. Client may send a new prompt. User messages that the agent has not yet read stay queued for a later turn. If the session has `async_tools` enabled, it can stay `running` with no time limit. The client can send a new prompt before it goes idle, which can end open tool calls. It can also go idle with `requires_action` if a tool call still waits on the client.

          - `BetaManagedAgentsRetryStatusTerminal object`

            The session encountered a terminal error and will transition to `terminated` state.

      - `BetaManagedAgentsRepositoryForbiddenErrorObject object`

        The repository host refused access to the repository.

        - `type: "repository_forbidden_error"`

        - `message: string`

          Human-readable error description.

        - `repository_url: string or null`

          URL of the repository that could not be cloned. Null when it could not be identified.

        - `retry_status: BetaManagedAgentsRetryStatusRetrying or BetaManagedAgentsRetryStatusExhausted or BetaManagedAgentsRetryStatusTerminal`

          What the client should do next. Always `retrying`: the session keeps running without the repository.

          - `BetaManagedAgentsRetryStatusRetrying object`

            The server is retrying automatically. Client should wait; the same error type may fire again as retrying, then once as exhausted when the retry budget runs out.

          - `BetaManagedAgentsRetryStatusExhausted object`

            This turn is dead and the session returns to idle. Client may send a new prompt. User messages that the agent has not yet read stay queued for a later turn. If the session has `async_tools` enabled, it can stay `running` with no time limit. The client can send a new prompt before it goes idle, which can end open tool calls. It can also go idle with `requires_action` if a tool call still waits on the client.

          - `BetaManagedAgentsRetryStatusTerminal object`

            The session encountered a terminal error and will transition to `terminated` state.

      - `BetaManagedAgentsRepositoryNotFoundErrorObject object`

        The repository host reported the repository as not found.

        - `type: "repository_not_found_error"`

        - `message: string`

          Human-readable error description.

        - `repository_url: string or null`

          URL of the repository that could not be cloned. Null when it could not be identified.

        - `retry_status: BetaManagedAgentsRetryStatusRetrying or BetaManagedAgentsRetryStatusExhausted or BetaManagedAgentsRetryStatusTerminal`

          What the client should do next. Always `retrying`: the session keeps running without the repository.

          - `BetaManagedAgentsRetryStatusRetrying object`

            The server is retrying automatically. Client should wait; the same error type may fire again as retrying, then once as exhausted when the retry budget runs out.

          - `BetaManagedAgentsRetryStatusExhausted object`

            This turn is dead and the session returns to idle. Client may send a new prompt. User messages that the agent has not yet read stay queued for a later turn. If the session has `async_tools` enabled, it can stay `running` with no time limit. The client can send a new prompt before it goes idle, which can end open tool calls. It can also go idle with `requires_action` if a tool call still waits on the client.

          - `BetaManagedAgentsRetryStatusTerminal object`

            The session encountered a terminal error and will transition to `terminated` state.

      - `BetaManagedAgentsRepositoryCheckoutErrorObject object`

        The requested branch or commit does not exist in the repository.

        - `type: "repository_checkout_error"`

        - `message: string`

          Human-readable error description.

        - `repository_url: string or null`

          URL of the repository that could not be cloned. Null when it could not be identified.

        - `retry_status: BetaManagedAgentsRetryStatusRetrying or BetaManagedAgentsRetryStatusExhausted or BetaManagedAgentsRetryStatusTerminal`

          What the client should do next. Always `retrying`: the session keeps running without the repository.

          - `BetaManagedAgentsRetryStatusRetrying object`

            The server is retrying automatically. Client should wait; the same error type may fire again as retrying, then once as exhausted when the retry budget runs out.

          - `BetaManagedAgentsRetryStatusExhausted object`

            This turn is dead and the session returns to idle. Client may send a new prompt. User messages that the agent has not yet read stay queued for a later turn. If the session has `async_tools` enabled, it can stay `running` with no time limit. The client can send a new prompt before it goes idle, which can end open tool calls. It can also go idle with `requires_action` if a tool call still waits on the client.

          - `BetaManagedAgentsRetryStatusTerminal object`

            The session encountered a terminal error and will transition to `terminated` state.

      - `BetaManagedAgentsRepositoryCloneErrorObject object`

        The repository could not be cloned.

        - `type: "repository_clone_error"`

        - `message: string`

          Human-readable error description.

        - `repository_url: string or null`

          URL of the repository that could not be cloned. Null when it could not be identified.

        - `retry_status: BetaManagedAgentsRetryStatusRetrying or BetaManagedAgentsRetryStatusExhausted or BetaManagedAgentsRetryStatusTerminal`

          What the client should do next. Always `retrying`: the session keeps running without the repository.

          - `BetaManagedAgentsRetryStatusRetrying object`

            The server is retrying automatically. Client should wait; the same error type may fire again as retrying, then once as exhausted when the retry budget runs out.

          - `BetaManagedAgentsRetryStatusExhausted object`

            This turn is dead and the session returns to idle. Client may send a new prompt. User messages that the agent has not yet read stay queued for a later turn. If the session has `async_tools` enabled, it can stay `running` with no time limit. The client can send a new prompt before it goes idle, which can end open tool calls. It can also go idle with `requires_action` if a tool call still waits on the client.

          - `BetaManagedAgentsRetryStatusTerminal object`

            The session encountered a terminal error and will transition to `terminated` state.

      - `BetaManagedAgentsMediaDownloadFailedErrorObject object`

        The agent went on without an image or document, because its URL could not be downloaded.

        - `type: "media_download_failed_error"`

        - `content_index: number or null`

          The block's zero-based position in that event's `content`. Null when the position is not known.

          format: int32

        - `event_id: string or null`

          The `id` of the event whose `content` holds the block. Null when the event is not known.

        - `message: string`

          Human-readable error description.

        - `retry_status: BetaManagedAgentsRetryStatusRetrying or BetaManagedAgentsRetryStatusExhausted or BetaManagedAgentsRetryStatusTerminal`

          What the client should do next. Always `retrying`: the session keeps running without the content block.

          - `BetaManagedAgentsRetryStatusRetrying object`

            The server is retrying automatically. Client should wait; the same error type may fire again as retrying, then once as exhausted when the retry budget runs out.

          - `BetaManagedAgentsRetryStatusExhausted object`

            This turn is dead and the session returns to idle. Client may send a new prompt. User messages that the agent has not yet read stay queued for a later turn. If the session has `async_tools` enabled, it can stay `running` with no time limit. The client can send a new prompt before it goes idle, which can end open tool calls. It can also go idle with `requires_action` if a tool call still waits on the client.

          - `BetaManagedAgentsRetryStatusTerminal object`

            The session encountered a terminal error and will transition to `terminated` state.

      - `BetaManagedAgentsMediaProcessingFailedErrorObject object`

        The agent went on without an image or document, because its content could not be read.

        - `type: "media_processing_failed_error"`

        - `content_index: number or null`

          The block's zero-based position in that event's `content`. Null when the position is not known.

          format: int32

        - `event_id: string or null`

          The `id` of the event whose `content` holds the block. Null when the event is not known.

        - `message: string`

          Human-readable error description.

        - `retry_status: BetaManagedAgentsRetryStatusRetrying or BetaManagedAgentsRetryStatusExhausted or BetaManagedAgentsRetryStatusTerminal`

          What the client should do next. Always `retrying`: the session keeps running without the content block.

          - `BetaManagedAgentsRetryStatusRetrying object`

            The server is retrying automatically. Client should wait; the same error type may fire again as retrying, then once as exhausted when the retry budget runs out.

          - `BetaManagedAgentsRetryStatusExhausted object`

            This turn is dead and the session returns to idle. Client may send a new prompt. User messages that the agent has not yet read stay queued for a later turn. If the session has `async_tools` enabled, it can stay `running` with no time limit. The client can send a new prompt before it goes idle, which can end open tool calls. It can also go idle with `requires_action` if a tool call still waits on the client.

          - `BetaManagedAgentsRetryStatusTerminal object`

            The session encountered a terminal error and will transition to `terminated` state.

      - `BetaManagedAgentsImageDimensionsTooLargeErrorObject object`

        The agent went on without an image, because its width or height is over the limit. The limit is lower on a model request with many images.

        - `type: "image_dimensions_too_large_error"`

        - `content_index: number or null`

          The block's zero-based position in that event's `content`. Null when the position is not known.

          format: int32

        - `event_id: string or null`

          The `id` of the event whose `content` holds the block. Null when the event is not known.

        - `message: string`

          Human-readable error description.

        - `retry_status: BetaManagedAgentsRetryStatusRetrying or BetaManagedAgentsRetryStatusExhausted or BetaManagedAgentsRetryStatusTerminal`

          What the client should do next. Always `retrying`: the session keeps running without the content block.

          - `BetaManagedAgentsRetryStatusRetrying object`

            The server is retrying automatically. Client should wait; the same error type may fire again as retrying, then once as exhausted when the retry budget runs out.

          - `BetaManagedAgentsRetryStatusExhausted object`

            This turn is dead and the session returns to idle. Client may send a new prompt. User messages that the agent has not yet read stay queued for a later turn. If the session has `async_tools` enabled, it can stay `running` with no time limit. The client can send a new prompt before it goes idle, which can end open tool calls. It can also go idle with `requires_action` if a tool call still waits on the client.

          - `BetaManagedAgentsRetryStatusTerminal object`

            The session encountered a terminal error and will transition to `terminated` state.

      - `BetaManagedAgentsFileNotFoundErrorObject object`

        The agent went on without an image or document, because its File no longer exists or the session cannot access it.

        - `type: "file_not_found_error"`

        - `content_index: number or null`

          The block's zero-based position in that event's `content`. Null when the position is not known.

          format: int32

        - `event_id: string or null`

          The `id` of the event whose `content` holds the block. Null when the event is not known.

        - `message: string`

          Human-readable error description.

        - `retry_status: BetaManagedAgentsRetryStatusRetrying or BetaManagedAgentsRetryStatusExhausted or BetaManagedAgentsRetryStatusTerminal`

          What the client should do next. Always `retrying`: the session keeps running without the content block.

          - `BetaManagedAgentsRetryStatusRetrying object`

            The server is retrying automatically. Client should wait; the same error type may fire again as retrying, then once as exhausted when the retry budget runs out.

          - `BetaManagedAgentsRetryStatusExhausted object`

            This turn is dead and the session returns to idle. Client may send a new prompt. User messages that the agent has not yet read stay queued for a later turn. If the session has `async_tools` enabled, it can stay `running` with no time limit. The client can send a new prompt before it goes idle, which can end open tool calls. It can also go idle with `requires_action` if a tool call still waits on the client.

          - `BetaManagedAgentsRetryStatusTerminal object`

            The session encountered a terminal error and will transition to `terminated` state.

      - `BetaManagedAgentsMediaRejectedErrorObject object`

        The agent went on without an image or document, because a model request was rejected for a cause that has no type of its own. The image or document may be fine.

        - `type: "media_rejected_error"`

        - `content_index: number or null`

          The block's zero-based position in that event's `content`. Null when the position is not known.

          format: int32

        - `event_id: string or null`

          The `id` of the event whose `content` holds the block. Null when the event is not known.

        - `message: string`

          Human-readable error description.

        - `retry_status: BetaManagedAgentsRetryStatusRetrying or BetaManagedAgentsRetryStatusExhausted or BetaManagedAgentsRetryStatusTerminal`

          What the client should do next. Always `retrying`: the session keeps running without the content block.

          - `BetaManagedAgentsRetryStatusRetrying object`

            The server is retrying automatically. Client should wait; the same error type may fire again as retrying, then once as exhausted when the retry budget runs out.

          - `BetaManagedAgentsRetryStatusExhausted object`

            This turn is dead and the session returns to idle. Client may send a new prompt. User messages that the agent has not yet read stay queued for a later turn. If the session has `async_tools` enabled, it can stay `running` with no time limit. The client can send a new prompt before it goes idle, which can end open tool calls. It can also go idle with `requires_action` if a tool call still waits on the client.

          - `BetaManagedAgentsRetryStatusTerminal object`

            The session encountered a terminal error and will transition to `terminated` state.

    - `processed_at: string`

      Timestamp when the error occurred.

      format: date-time

  - `BetaManagedAgentsSessionStatusRescheduledEvent object`

    Indicates the session is recovering from an error state and is rescheduled for execution.

    - `type: "session.status_rescheduled"`

    - `id: string`

      Unique identifier for this event.

    - `processed_at: string`

      Timestamp of status change.

      format: date-time

  - `BetaManagedAgentsSessionStatusRunningEvent object`

    Indicates the session is actively running and the agent is working.

    - `type: "session.status_running"`

    - `id: string`

      Unique identifier for this event.

    - `processed_at: string`

      Timestamp of status change.

      format: date-time

  - `BetaManagedAgentsSessionStatusIdleEvent object`

    Indicates the agent has paused and is awaiting user input.

    - `type: "session.status_idle"`

    - `id: string`

      Unique identifier for this event.

    - `processed_at: string`

      Timestamp of status change.

      format: date-time

    - `stop_details: BetaManagedAgentsSessionRefusalStopDetails or null`

      Structured information about why the session stopped. `null` when there is nothing more to report.

      - `type: "refusal"`

      - `category: "cyber" or "bio" or "frontier_llm" or 3 more or null`

        The policy category that triggered the refusal, or `null` when there is no named category. New values can be added over time.

        - `"cyber"`

        - `"bio"`

        - `"frontier_llm"`

        - `"reasoning_extraction"`

        - `"general_harms"`

        - `"cryptanalysis"`

      - `explanation: string or null`

        Human-readable explanation of the refusal, or `null` when none is available. The wording can change, so do not parse it.

    - `stop_reason: BetaManagedAgentsSessionEndTurn or BetaManagedAgentsSessionRequiresAction or BetaManagedAgentsSessionRetriesExhausted or 2 more`

      - `BetaManagedAgentsSessionEndTurn object`

        The agent completed its turn naturally and is ready for the next user message.

        - `type: "end_turn"`

      - `BetaManagedAgentsSessionRequiresAction object`

        The agent is idle waiting on one or more blocking user-input events (tool confirmation, custom tool result, etc.). Resolving all of them transitions the session back to running. If the session has `async_tools` enabled, it can also go back to running after some of them are resolved, after an accepted `user.message`, or with no input from the client.

        - `type: "requires_action"`

        - `event_ids: array of string`

          The ids of events the agent is blocked on. Resolving fewer than all re-emits `session.status_idle` with the remainder. If the session has `async_tools` enabled, it can go to `running` first, and the next idle event can list other ids. Several idle events can list the same id, so execute each call only once.

      - `BetaManagedAgentsSessionRetriesExhausted object`

        The turn ended because repeated errors exhausted the retry budget or an error escalated to `retry_status: 'exhausted'`.

        - `type: "retries_exhausted"`

      - `BetaManagedAgentsSessionBudgetReached object`

        The agent stopped because the session's tracked list cost reached its budget, or because its usage includes a model with no list price (which the budget cannot measure). Raise the budget to continue — or, if raising is rejected because a model has no list price, remove the budget.

        - `type: "budget_reached"`

      - `BetaManagedAgentsSessionRefusal object`

        The turn ended because the model's response was refused, for example by a safety classifier.

        - `type: "refusal"`

  - `BetaManagedAgentsSessionStatusTerminatedEvent object`

    Indicates the session has terminated, either due to an error or completion.

    - `type: "session.status_terminated"`

    - `id: string`

      Unique identifier for this event.

    - `processed_at: string`

      Timestamp of status change.

      format: date-time

  - `BetaManagedAgentsSessionThreadCreatedEvent object`

    Emitted when a child thread is created. Written to the parent thread's output stream so clients observing the session see child creation.

    - `type: "session.thread_created"`

    - `id: string`

      Unique identifier for this event.

    - `agent_name: string`

      Name of the callable agent the thread runs.

    - `processed_at: string`

      Timestamp when the thread was created.

      format: date-time

    - `session_thread_id: string`

      Public `sthr_` ID of the newly created thread.

    - `workflow_run_id: string or null`

      Identifier of the workflow run that created the thread, or `null` for any other thread.

  - `BetaManagedAgentsSpanOutcomeEvaluationStartEvent object`

    Emitted when an outcome evaluation cycle begins.

    - `type: "span.outcome_evaluation_start"`

    - `id: string`

      Unique identifier for this event.

    - `iteration: number`

      0-indexed revision cycle. 0 is the first evaluation; 1 is the re-evaluation after the first revision; etc.

      format: int32

    - `outcome_id: string`

      The `outc_` ID of the outcome being evaluated.

    - `processed_at: string`

      Timestamp when outcome evaluation started.

      format: date-time

  - `BetaManagedAgentsSpanOutcomeEvaluationEndEvent object`

    Emitted when an outcome evaluation cycle completes. Carries the verdict and aggregate token usage. A verdict of `needs_revision` means another evaluation cycle follows; `satisfied`, `max_iterations_reached`, `failed`, or `interrupted` are terminal — no further evaluation cycles follow.

    - `type: "span.outcome_evaluation_end"`

    - `id: string`

      Unique identifier for this event.

    - `explanation: string`

      Human-readable explanation of the verdict. For `needs_revision`, describes which criteria failed and why.

    - `iteration: number`

      0-indexed revision cycle, matching the corresponding `span.outcome_evaluation_start`.

      format: int32

    - `outcome_evaluation_start_id: string`

      The id of the corresponding `span.outcome_evaluation_start` event.

    - `outcome_id: string`

      The `outc_` ID of the outcome being evaluated.

    - `processed_at: string`

      Timestamp when outcome evaluation ended.

      format: date-time

    - `result: string`

      Evaluation verdict. 'satisfied': criteria met, session goes idle. 'needs_revision': criteria not met, another revision cycle follows. 'max_iterations_reached': evaluation budget exhausted with criteria still unmet — one final acknowledgment turn follows before the session goes idle, but no further evaluation runs. 'failed': grader determined the rubric does not apply to the deliverables. 'interrupted': user sent an interrupt while evaluation was in progress.

    - `usage: BetaManagedAgentsSpanModelUsage`

      Aggregate token usage for this evaluation cycle. Sums across all grader model requests within the cycle.

      - `cache_creation_input_tokens: number`

        Tokens used to create prompt cache in this request.

        format: int32

      - `cache_read_input_tokens: number`

        Tokens read from prompt cache in this request.

        format: int32

      - `input_tokens: number`

        Input tokens consumed by this request.

        format: int32

      - `output_tokens: number`

        Output tokens generated by this request.

        format: int32

      - `speed: optional "standard" or "fast" or null`

        Inference speed tier this request actually ran at. Mirrors `usage.speed` on /v1/messages. Only present when the fast-mode beta is active.

        - `"standard"`

        - `"fast"`

  - `BetaManagedAgentsSpanModelRequestStartEvent object`

    Emitted when a model request is initiated by the agent.

    - `type: "span.model_request_start"`

    - `id: string`

      Unique identifier for this event.

    - `processed_at: string`

      Timestamp when the model request started.

      format: date-time

  - `BetaManagedAgentsSpanModelRequestEndEvent object`

    Emitted when a model request completes.

    - `type: "span.model_request_end"`

    - `id: string`

      Unique identifier for this event.

    - `is_error: boolean or null`

      Whether the model request resulted in an error.

    - `model_request_start_id: string`

      The id of the corresponding `span.model_request_start` event.

    - `model_usage: BetaManagedAgentsSpanModelUsage`

      Token usage for this model request.

    - `processed_at: string`

      Timestamp when the model request completed.

      format: date-time

  - `BetaManagedAgentsSpanOutcomeEvaluationOngoingEvent object`

    Periodic heartbeat emitted while an outcome evaluation cycle is in progress. Distinguishes 'evaluation is actively running' from 'evaluation is stuck' between the corresponding `span.outcome_evaluation_start` and `span.outcome_evaluation_end` events.

    - `type: "span.outcome_evaluation_ongoing"`

    - `id: string`

      Unique identifier for this event.

    - `iteration: number`

      0-indexed revision cycle, matching the corresponding `span.outcome_evaluation_start`.

      format: int32

    - `outcome_id: string`

      The `outc_` ID of the outcome being evaluated.

    - `processed_at: string`

      Timestamp when this heartbeat was emitted.

      format: date-time

  - `BetaManagedAgentsUserDefineOutcomeEvent object`

    Echo of a `user.define_outcome` input event. Carries the server-generated `outcome_id` that subsequent `span.outcome_evaluation_*` events reference.

    - `type: "user.define_outcome"`

    - `id: string`

      Unique identifier for this event.

    - `description: string`

      What the agent should produce. Copied from the input event.

    - `max_iterations: number or null`

      Evaluate-then-revise cycles before giving up. Default 3, max 20.

      format: int32

    - `outcome_id: string`

      Server-generated `outc_` ID for this outcome. Referenced by `span.outcome_evaluation_*` events and the session's `outcome_evaluations` list.

    - `processed_at: string`

      Timestamp when the outcome was accepted.

      format: date-time

    - `rubric: BetaManagedAgentsFileRubric or BetaManagedAgentsTextRubric`

      How to grade the outcome. File rubrics are currently resolved to their text content; clients should handle both variants.

      - `BetaManagedAgentsFileRubric object`

        Rubric referenced by a file uploaded via the Files API.

        - `type: "file"`

        - `file_id: string`

          ID of the rubric file.

      - `BetaManagedAgentsTextRubric object`

        Rubric content provided inline as text.

        - `type: "text"`

        - `content: string`

          Rubric content. Plain text or markdown — the grader treats it as freeform text.

  - `BetaManagedAgentsSessionDeletedEvent object`

    Emitted when a session has been deleted. Terminates any active event stream — no further events will be emitted for this session.

    - `type: "session.deleted"`

    - `id: string`

      Unique identifier for this event.

    - `processed_at: string`

      Timestamp when the session was deleted.

      format: date-time

  - `BetaManagedAgentsSessionThreadStatusRunningEvent object`

    A session thread has begun executing. Emitted on the thread's own stream and cross-posted to the primary stream for child threads.

    - `type: "session.thread_status_running"`

    - `id: string`

      Unique identifier for this event.

    - `agent_name: string`

      Name of the agent the thread runs.

    - `processed_at: string`

      Timestamp of the status transition.

      format: date-time

    - `session_thread_id: string`

      Public sthr_ ID of the thread that started running.

  - `BetaManagedAgentsSessionThreadStatusIdleEvent object`

    A session thread has yielded and is awaiting input. Emitted on the thread's own stream and cross-posted to the primary stream for child threads.

    - `type: "session.thread_status_idle"`

    - `id: string`

      Unique identifier for this event.

    - `agent_name: string`

      Name of the agent the thread runs.

    - `processed_at: string`

      Timestamp of the status transition.

      format: date-time

    - `session_thread_id: string`

      Public sthr_ ID of the thread that went idle.

    - `stop_details: BetaManagedAgentsSessionRefusalStopDetails or null`

      Structured information about why the thread stopped. `null` when there is nothing more to report.

    - `stop_reason: BetaManagedAgentsSessionEndTurn or BetaManagedAgentsSessionRequiresAction or BetaManagedAgentsSessionRetriesExhausted or 2 more`

      - `BetaManagedAgentsSessionEndTurn object`

        The agent completed its turn naturally and is ready for the next user message.

      - `BetaManagedAgentsSessionRequiresAction object`

        The agent is idle waiting on one or more blocking user-input events (tool confirmation, custom tool result, etc.). Resolving all of them transitions the session back to running. If the session has `async_tools` enabled, it can also go back to running after some of them are resolved, after an accepted `user.message`, or with no input from the client.

      - `BetaManagedAgentsSessionRetriesExhausted object`

        The turn ended because repeated errors exhausted the retry budget or an error escalated to `retry_status: 'exhausted'`.

      - `BetaManagedAgentsSessionBudgetReached object`

        The agent stopped because the session's tracked list cost reached its budget, or because its usage includes a model with no list price (which the budget cannot measure). Raise the budget to continue — or, if raising is rejected because a model has no list price, remove the budget.

      - `BetaManagedAgentsSessionRefusal object`

        The turn ended because the model's response was refused, for example by a safety classifier.

  - `BetaManagedAgentsSessionThreadStatusTerminatedEvent object`

    A session thread has terminated and will accept no further input. Emitted on the thread's own stream and cross-posted to the primary stream for child threads.

    - `type: "session.thread_status_terminated"`

    - `id: string`

      Unique identifier for this event.

    - `agent_name: string`

      Name of the agent the thread runs.

    - `processed_at: string`

      Timestamp of the status transition.

      format: date-time

    - `session_thread_id: string`

      Public sthr_ ID of the thread that terminated.

  - `BetaManagedAgentsUserToolResultEvent object`

    Event sent by the client providing the result of an agent-toolset tool execution. Only valid on `self_hosted` environments, where sandbox-routed tools are executed by the client rather than the server.

    - `type: "user.tool_result"`

    - `id: string`

      Unique identifier for this event.

    - `tool_use_id: string`

      The id of the `agent.tool_use` event this result corresponds to, which can be found in the last `session.status_idle` [event's](https://platform.claude.com/docs/en/api/beta/sessions/events/list?sdk=http#beta_managed_agents_session_requires_action.event_ids) `stop_reason.event_ids` field. If the session has `async_tools` enabled, the session may never enter the idle state, so watch for `agent.tool_use` events and not session status. Run a call only if its `evaluated_permission` is `allow`, or after a `user.tool_confirmation` allows it.

    - `content: optional array of BetaManagedAgentsTextBlock or BetaManagedAgentsImageBlock or BetaManagedAgentsDocumentBlock or BetaManagedAgentsSearchResultBlock`

      The result content returned by the tool.

      - `BetaManagedAgentsTextBlock object`

        Regular text content.

      - `BetaManagedAgentsImageBlock object`

        Image content specified directly as base64 data or as a reference via a URL.

      - `BetaManagedAgentsDocumentBlock object`

        Document content, either specified directly as base64 data, as text, or as a reference via a URL.

      - `BetaManagedAgentsSearchResultBlock object`

        A block containing a web search result.

    - `is_error: optional boolean or null`

      Whether the tool execution resulted in an error.

    - `processed_at: optional string or null`

      Timestamp when this result was processed.

      format: date-time

    - `session_thread_id: optional string or null`

      Set by the server to the subagent thread this result was routed to. Omitted when it was routed to the primary thread.

  - `BetaManagedAgentsSessionThreadStatusRescheduledEvent object`

    A session thread hit a transient error and is retrying automatically. Emitted on the thread's own stream and cross-posted to the primary stream for child threads.

    - `type: "session.thread_status_rescheduled"`

    - `id: string`

      Unique identifier for this event.

    - `agent_name: string`

      Name of the agent the thread runs.

    - `processed_at: string`

      Timestamp of the status transition.

      format: date-time

    - `session_thread_id: string`

      Public sthr_ ID of the thread that is retrying.

  - `BetaManagedAgentsSessionUpdatedEvent object`

    Emitted when an UpdateSession request changed at least one field. Carries only the fields that changed; absent fields were not part of the update. The new configuration applies from the next turn.

    - `type: "session.updated"`

    - `id: string`

      Unique identifier for this event.

    - `processed_at: string`

      Timestamp when the update was applied.

      format: date-time

    - `agent: optional BetaManagedAgentsSessionAgent or null`

      The session's effective agent configuration after the update. Present only when the update changed `agent` (tools or mcp_servers); when present it is the full materialised snapshot, not a diff.

      - `type: "agent"`

      - `id: string`

      - `description: string or null`

      - `execution_identity: BetaManagedAgentsExecutionIdentity`

        Execution principal snapshotted from the agent at session creation. Always present; `{"type": "service_account"}` when runs carry no customer-named principal.

        - `BetaManagedAgentsAWSRoleExecutionIdentity object`

          An AWS IAM role principal as returned in API responses.

          - `type: "aws_role"`

          - `role_arn: string`

            The IAM role's ARN.

        - `BetaManagedAgentsServiceAccountExecutionIdentity object`

          The Anthropic-managed service account as returned in API responses.

          - `type: "service_account"`

      - `mcp_servers: array of BetaManagedAgentsMCPServerURLDefinition`

        - `type: "url"`

        - `name: string`

        - `url: string`

      - `model: BetaManagedAgentsModelConfig`

        Model identifier and configuration.

        - `id: BetaManagedAgentsModel`

          The model that will power your agent.

          See [models](https://docs.anthropic.com/en/docs/models-overview) for additional details and options.

          - `"claude-opus-5-6"`

            Powerful intelligence for coding, knowledge work, and long-running agents

          - `"claude-sonnet-5-6"`

            Efficient model for coding and agents

          - `"claude-fable-5-2"`

            Built for the most ambitious work in coding, enterprise workflows, and the sciences

          - `"claude-haiku-5-5"`

            Fastest model for high-volume, real-time tasks

          - `"claude-sonnet-5-5"`

            Efficient model for coding and agents

          - `"claude-opus-5-5"`

            Powerful intelligence for coding, knowledge work, and long-running agents

          - `"claude-fable-5-1"`

            Frontier intelligence for ambitious tasks across coding, scientific discovery, and enterprise workflows

          - `"claude-sonnet-5"`

            Efficient model for coding and agents

          - `"claude-fable-5"`

            Next generation of intelligence for the hardest knowledge work and coding problems

          - `"claude-opus-5"`

            Powerful intelligence for long-running agents and coding

          - `"claude-opus-4-8"`

            Powerful intelligence for long-running agents and coding

          - `"claude-opus-4-7"`

            Powerful intelligence for long-running agents and coding

          - `"claude-opus-4-6"`

            Powerful intelligence for long-running agents and coding

          - `"claude-sonnet-4-6"`

            Best combination of speed and intelligence

          - `"claude-haiku-4-5"`

          - `"claude-haiku-4-5-20251001"`

          - `"claude-opus-4-5"`

            **Deprecated**: Will reach end-of-life on January 22, 2027. Please migrate to claude-opus-5-5. Visit https://docs.anthropic.com/en/docs/resources/model-deprecations for more information.

            Powerful intelligence for long-running agents and coding

          - `"claude-opus-4-5-20251101"`

            **Deprecated**: Will reach end-of-life on January 22, 2027. Please migrate to claude-opus-5-5. Visit https://docs.anthropic.com/en/docs/resources/model-deprecations for more information.

            Powerful intelligence for long-running agents and coding

          - `string`

        - `effort: optional BetaManagedAgentsEffortLow or BetaManagedAgentsEffortMedium or BetaManagedAgentsEffortHigh or 2 more`

          How hard Claude works on each inference call. One of `low`, `medium`, `high`, `xhigh`, `max`. Always present; resolved to the per-model default at save time when not supplied.

          - `BetaManagedAgentsEffortLow object`

            Low effort. Favors latency over reasoning depth.

            - `type: "low"`

          - `BetaManagedAgentsEffortMedium object`

            Medium effort. Balances latency and reasoning depth.

            - `type: "medium"`

          - `BetaManagedAgentsEffortHigh object`

            High effort. Favors reasoning depth.

            - `type: "high"`

          - `BetaManagedAgentsEffortXHigh object`

            Extra-high effort. Not all models accept this level.

            - `type: "xhigh"`

          - `BetaManagedAgentsEffortMax object`

            Maximum effort. Favors reasoning depth over latency.

            - `type: "max"`

        - `inference_geo: optional string`

          Geographic region for model inference. When unset, requests fall through to the workspace's default_inference_geo.

        - `speed: optional "standard" or "fast"`

          Inference speed mode. `fast` provides significantly faster output token generation at premium pricing. Defaults to `standard`. Not all models support `fast`; invalid combinations are rejected at create time.

          - `"standard"`

          - `"fast"`

      - `multiagent: BetaManagedAgentsSessionMultiagent or null`

        Resolved multiagent orchestration configuration. Null when the agent is single-threaded.

        - `BetaManagedAgentsSessionMultiagentCoordinator object`

          Resolved coordinator topology with full agent definitions for each roster member.

          - `type: "coordinator"`

          - `agents: array of BetaManagedAgentsSessionThreadAgent or BetaManagedAgentsAdvisor`

            Full `agent` definitions the coordinator may spawn as session threads.

            - `BetaManagedAgentsSessionThreadAgent object`

              Resolved `agent` definition for a single `session_thread`. Snapshot of the agent at thread creation time. The multiagent roster is not repeated here; read it from `Session.agent`.

              - `type: "agent"`

              - `id: string`

              - `description: string or null`

              - `execution_identity: BetaManagedAgentsExecutionIdentity`

                Execution principal snapshotted from the agent at session creation. Always present; `{"type": "service_account"}` when runs carry no customer-named principal.

              - `mcp_servers: array of BetaManagedAgentsMCPServerURLDefinition`

                - `type: "url"`

                - `name: string`

                - `url: string`

              - `model: BetaManagedAgentsModelConfig`

                Model identifier and configuration.

              - `name: string`

              - `skills: array of BetaManagedAgentsAnthropicSkill or BetaManagedAgentsCustomSkill`

                - `BetaManagedAgentsAnthropicSkill object`

                  A resolved Anthropic-managed skill.

                  - `type: "anthropic"`

                  - `skill_id: string`

                  - `version: string`

                - `BetaManagedAgentsCustomSkill object`

                  A resolved user-created custom skill.

                  - `type: "custom"`

                  - `skill_id: string`

                  - `version: string`

              - `system: string or null`

              - `tools: array of BetaManagedAgentsAgentToolset20260401 or BetaManagedAgentsMCPToolset or BetaManagedAgentsCustomTool`

                - `BetaManagedAgentsAgentToolset20260401 object`

                  - `type: "agent_toolset_20260401"`

                  - `configs: array of BetaManagedAgentsAgentToolConfig`

                    - `BetaManagedAgentsBashToolConfig object`

                      Configuration for the bash tool.

                      - `type: "bash"`

                      - `enabled: boolean`

                      - `name: "bash"`

                      - `permission_policy: BetaManagedAgentsAlwaysAllowPolicy or BetaManagedAgentsAlwaysAskPolicy or BetaManagedAgentsAutoPolicy`

                        Permission policy for tool execution.

                        - `BetaManagedAgentsAlwaysAllowPolicy object`

                          Tool calls are automatically approved without user confirmation.

                          - `type: "always_allow"`

                        - `BetaManagedAgentsAlwaysAskPolicy object`

                          Tool calls require user confirmation before execution.

                          - `type: "always_ask"`

                        - `BetaManagedAgentsAutoPolicy object`

                          The server decides each tool call individually: it judges, from the tool, its input, and the session content so far, whether the call is safe to execute or high-risk, and evaluates it to allow when judged safe and to deny when judged high-risk. A call the server cannot reach a judgement on evaluates to ask, or for some causes to deny, for example when the organization is out of credits or has reached a spend limit.

                          - `type: "auto"`

                    - `BetaManagedAgentsEditToolConfig object`

                      Configuration for the edit tool.

                      - `type: "edit"`

                      - `enabled: boolean`

                      - `name: "edit"`

                      - `permission_policy: BetaManagedAgentsAlwaysAllowPolicy or BetaManagedAgentsAlwaysAskPolicy or BetaManagedAgentsAutoPolicy`

                        Permission policy for tool execution.

                        - `BetaManagedAgentsAlwaysAllowPolicy object`

                          Tool calls are automatically approved without user confirmation.

                        - `BetaManagedAgentsAlwaysAskPolicy object`

                          Tool calls require user confirmation before execution.

                        - `BetaManagedAgentsAutoPolicy object`

                          The server decides each tool call individually: it judges, from the tool, its input, and the session content so far, whether the call is safe to execute or high-risk, and evaluates it to allow when judged safe and to deny when judged high-risk. A call the server cannot reach a judgement on evaluates to ask, or for some causes to deny, for example when the organization is out of credits or has reached a spend limit.

                    - `BetaManagedAgentsReadToolConfig object`

                      Configuration for the read tool.

                      - `type: "read"`

                      - `enabled: boolean`

                      - `name: "read"`

                      - `permission_policy: BetaManagedAgentsAlwaysAllowPolicy or BetaManagedAgentsAlwaysAskPolicy or BetaManagedAgentsAutoPolicy`

                        Permission policy for tool execution.

                        - `BetaManagedAgentsAlwaysAllowPolicy object`

                          Tool calls are automatically approved without user confirmation.

                        - `BetaManagedAgentsAlwaysAskPolicy object`

                          Tool calls require user confirmation before execution.

                        - `BetaManagedAgentsAutoPolicy object`

                          The server decides each tool call individually: it judges, from the tool, its input, and the session content so far, whether the call is safe to execute or high-risk, and evaluates it to allow when judged safe and to deny when judged high-risk. A call the server cannot reach a judgement on evaluates to ask, or for some causes to deny, for example when the organization is out of credits or has reached a spend limit.

                    - `BetaManagedAgentsWriteToolConfig object`

                      Configuration for the write tool.

                      - `type: "write"`

                      - `enabled: boolean`

                      - `name: "write"`

                      - `permission_policy: BetaManagedAgentsAlwaysAllowPolicy or BetaManagedAgentsAlwaysAskPolicy or BetaManagedAgentsAutoPolicy`

                        Permission policy for tool execution.

                        - `BetaManagedAgentsAlwaysAllowPolicy object`

                          Tool calls are automatically approved without user confirmation.

                        - `BetaManagedAgentsAlwaysAskPolicy object`

                          Tool calls require user confirmation before execution.

                        - `BetaManagedAgentsAutoPolicy object`

                          The server decides each tool call individually: it judges, from the tool, its input, and the session content so far, whether the call is safe to execute or high-risk, and evaluates it to allow when judged safe and to deny when judged high-risk. A call the server cannot reach a judgement on evaluates to ask, or for some causes to deny, for example when the organization is out of credits or has reached a spend limit.

                    - `BetaManagedAgentsGlobToolConfig object`

                      Configuration for the glob tool.

                      - `type: "glob"`

                      - `enabled: boolean`

                      - `name: "glob"`

                      - `permission_policy: BetaManagedAgentsAlwaysAllowPolicy or BetaManagedAgentsAlwaysAskPolicy or BetaManagedAgentsAutoPolicy`

                        Permission policy for tool execution.

                        - `BetaManagedAgentsAlwaysAllowPolicy object`

                          Tool calls are automatically approved without user confirmation.

                        - `BetaManagedAgentsAlwaysAskPolicy object`

                          Tool calls require user confirmation before execution.

                        - `BetaManagedAgentsAutoPolicy object`

                          The server decides each tool call individually: it judges, from the tool, its input, and the session content so far, whether the call is safe to execute or high-risk, and evaluates it to allow when judged safe and to deny when judged high-risk. A call the server cannot reach a judgement on evaluates to ask, or for some causes to deny, for example when the organization is out of credits or has reached a spend limit.

                    - `BetaManagedAgentsGrepToolConfig object`

                      Configuration for the grep tool.

                      - `type: "grep"`

                      - `enabled: boolean`

                      - `name: "grep"`

                      - `permission_policy: BetaManagedAgentsAlwaysAllowPolicy or BetaManagedAgentsAlwaysAskPolicy or BetaManagedAgentsAutoPolicy`

                        Permission policy for tool execution.

                        - `BetaManagedAgentsAlwaysAllowPolicy object`

                          Tool calls are automatically approved without user confirmation.

                        - `BetaManagedAgentsAlwaysAskPolicy object`

                          Tool calls require user confirmation before execution.

                        - `BetaManagedAgentsAutoPolicy object`

                          The server decides each tool call individually: it judges, from the tool, its input, and the session content so far, whether the call is safe to execute or high-risk, and evaluates it to allow when judged safe and to deny when judged high-risk. A call the server cannot reach a judgement on evaluates to ask, or for some causes to deny, for example when the organization is out of credits or has reached a spend limit.

                    - `BetaManagedAgentsWebFetchToolConfig object`

                      Configuration for the web_fetch tool.

                      - `type: "web_fetch"`

                      - `enabled: boolean`

                      - `name: "web_fetch"`

                      - `permission_policy: BetaManagedAgentsAlwaysAllowPolicy or BetaManagedAgentsAlwaysAskPolicy or BetaManagedAgentsAutoPolicy`

                        Permission policy for tool execution.

                        - `BetaManagedAgentsAlwaysAllowPolicy object`

                          Tool calls are automatically approved without user confirmation.

                        - `BetaManagedAgentsAlwaysAskPolicy object`

                          Tool calls require user confirmation before execution.

                        - `BetaManagedAgentsAutoPolicy object`

                          The server decides each tool call individually: it judges, from the tool, its input, and the session content so far, whether the call is safe to execute or high-risk, and evaluates it to allow when judged safe and to deny when judged high-risk. A call the server cannot reach a judgement on evaluates to ask, or for some causes to deny, for example when the organization is out of credits or has reached a spend limit.

                      - `url_sources: BetaManagedAgentsWebFetchURLSources or null`

                        Which sources contribute URLs the tool may fetch, always in the object form. Null when not set, which allows every source.

                        - `client_tool_results: BetaManagedAgentsWebFetchURLSourceToolFilter or null`

                          Which custom tools' results contribute URLs that may be fetched. Null when not set, which allows every custom tool's results.

                          - `BetaManagedAgentsWebFetchURLSourceAll object`

                            Every URL from this source may be fetched. This is the default.

                            - `type: "all"`

                          - `BetaManagedAgentsWebFetchURLSourceNone object`

                            This source contributes no URLs that may be fetched.

                            - `type: "none"`

                          - `BetaManagedAgentsWebFetchURLSourceOnly object`

                            Only the named tools' results contribute URLs that may be fetched.

                            - `type: "only"`

                            - `tools: array of BetaManagedAgentsWebFetchURLSourceToolReference`

                              The tools whose results contribute. Between 1 and 128 entries, each with a different name. An empty list is rejected; use "none" to allow no tool's results.

                              - `type: "tool_reference"`

                                Must be "tool_reference".

                              - `name: string`

                                Name of the tool. Compared exactly, so upper and lower case letters are different.

                                minLength: 1, maxLength: 128

                          - `BetaManagedAgentsWebFetchURLSourceExcept object`

                            Every tool's results contribute URLs that may be fetched, except the named tools' results.

                            - `type: "except"`

                            - `tools: array of BetaManagedAgentsWebFetchURLSourceToolReference`

                              The tools whose results do not contribute. Between 1 and 128 entries, each with a different name. An empty list is rejected; use "all" to leave out no tool's results.

                              - `type: "tool_reference"`

                                Must be "tool_reference".

                              - `name: string`

                                Name of the tool. Compared exactly, so upper and lower case letters are different.

                                minLength: 1, maxLength: 128

                        - `server_tool_results: BetaManagedAgentsWebFetchURLSourceToolFilter or null`

                          Which of the web_search and web_fetch tools' results contribute URLs that may be fetched. Null when not set, which allows both.

                        - `user_input: BetaManagedAgentsWebFetchURLSourceUserInput or null`

                          Whether URLs in the text of user messages may be fetched. Null when not set, which allows them.

                          - `BetaManagedAgentsWebFetchURLSourceAll object`

                            Every URL from this source may be fetched. This is the default.

                          - `BetaManagedAgentsWebFetchURLSourceNone object`

                            This source contributes no URLs that may be fetched.

                      - `allowed_domains: optional array of string`

                      - `blocked_domains: optional array of string`

                      - `max_content_tokens: optional number or null`

                        format: int32

                    - `BetaManagedAgentsWebSearchToolConfig object`

                      Configuration for the web_search tool.

                      - `type: "web_search"`

                      - `enabled: boolean`

                      - `name: "web_search"`

                      - `permission_policy: BetaManagedAgentsAlwaysAllowPolicy or BetaManagedAgentsAlwaysAskPolicy or BetaManagedAgentsAutoPolicy`

                        Permission policy for tool execution.

                        - `BetaManagedAgentsAlwaysAllowPolicy object`

                          Tool calls are automatically approved without user confirmation.

                        - `BetaManagedAgentsAlwaysAskPolicy object`

                          Tool calls require user confirmation before execution.

                        - `BetaManagedAgentsAutoPolicy object`

                          The server decides each tool call individually: it judges, from the tool, its input, and the session content so far, whether the call is safe to execute or high-risk, and evaluates it to allow when judged safe and to deny when judged high-risk. A call the server cannot reach a judgement on evaluates to ask, or for some causes to deny, for example when the organization is out of credits or has reached a spend limit.

                      - `allowed_domains: optional array of string`

                      - `blocked_domains: optional array of string`

                      - `user_location: optional BetaManagedAgentsUserLocation or null`

                        Approximate user location for search result localization.

                        - `type: "approximate"`

                          Location precision. Only "approximate" is supported.

                        - `city: optional string or null`

                          City name.

                          minLength: 1, maxLength: 255

                        - `country: optional string or null`

                          Two-letter ISO 3166-1 country code, uppercase.

                          pattern: ^[A-Z]{2}$

                        - `region: optional string or null`

                          Region or state name.

                          minLength: 1, maxLength: 255

                        - `timezone: optional string or null`

                          IANA timezone identifier, e.g. "America/Los_Angeles".

                          minLength: 1, maxLength: 255

                  - `default_config: BetaManagedAgentsAgentToolsetDefaultConfig`

                    Resolved default configuration for agent tools.

                    - `enabled: boolean`

                    - `permission_policy: BetaManagedAgentsAlwaysAllowPolicy or BetaManagedAgentsAlwaysAskPolicy or BetaManagedAgentsAutoPolicy`

                      Permission policy for tool execution.

                      - `BetaManagedAgentsAlwaysAllowPolicy object`

                        Tool calls are automatically approved without user confirmation.

                      - `BetaManagedAgentsAlwaysAskPolicy object`

                        Tool calls require user confirmation before execution.

                      - `BetaManagedAgentsAutoPolicy object`

                        The server decides each tool call individually: it judges, from the tool, its input, and the session content so far, whether the call is safe to execute or high-risk, and evaluates it to allow when judged safe and to deny when judged high-risk. A call the server cannot reach a judgement on evaluates to ask, or for some causes to deny, for example when the organization is out of credits or has reached a spend limit.

                - `BetaManagedAgentsMCPToolset object`

                  - `type: "mcp_toolset"`

                  - `configs: array of BetaManagedAgentsMCPToolConfig`

                    - `enabled: boolean`

                    - `name: string`

                    - `permission_policy: BetaManagedAgentsAlwaysAllowPolicy or BetaManagedAgentsAlwaysAskPolicy or BetaManagedAgentsAutoPolicy`

                      Permission policy for tool execution.

                      - `BetaManagedAgentsAlwaysAllowPolicy object`

                        Tool calls are automatically approved without user confirmation.

                      - `BetaManagedAgentsAlwaysAskPolicy object`

                        Tool calls require user confirmation before execution.

                      - `BetaManagedAgentsAutoPolicy object`

                        The server decides each tool call individually: it judges, from the tool, its input, and the session content so far, whether the call is safe to execute or high-risk, and evaluates it to allow when judged safe and to deny when judged high-risk. A call the server cannot reach a judgement on evaluates to ask, or for some causes to deny, for example when the organization is out of credits or has reached a spend limit.

                  - `default_config: BetaManagedAgentsMCPToolsetDefaultConfig`

                    Resolved default configuration for all tools from an MCP server.

                    - `enabled: boolean`

                    - `permission_policy: BetaManagedAgentsAlwaysAllowPolicy or BetaManagedAgentsAlwaysAskPolicy or BetaManagedAgentsAutoPolicy`

                      Permission policy for tool execution.

                      - `BetaManagedAgentsAlwaysAllowPolicy object`

                        Tool calls are automatically approved without user confirmation.

                      - `BetaManagedAgentsAlwaysAskPolicy object`

                        Tool calls require user confirmation before execution.

                      - `BetaManagedAgentsAutoPolicy object`

                        The server decides each tool call individually: it judges, from the tool, its input, and the session content so far, whether the call is safe to execute or high-risk, and evaluates it to allow when judged safe and to deny when judged high-risk. A call the server cannot reach a judgement on evaluates to ask, or for some causes to deny, for example when the organization is out of credits or has reached a spend limit.

                  - `mcp_server_name: string`

                - `BetaManagedAgentsCustomTool object`

                  A custom tool as returned in API responses.

                  - `type: "custom"`

                  - `description: string`

                  - `input_schema: BetaManagedAgentsCustomToolInputSchema`

                    JSON Schema for custom tool input parameters.

                    - `type: "object"`

                    - `properties: optional map[unknown] or null`

                    - `required: optional array of string or null`

                  - `name: string`

                  - `permission_policy: optional BetaManagedAgentsAlwaysAllowPolicy or BetaManagedAgentsAlwaysAskPolicy or BetaManagedAgentsAutoPolicy`

                    Permission policy for this tool. Can be absent when none was set, which means always_allow.

                    - `BetaManagedAgentsAlwaysAllowPolicy object`

                      Tool calls are automatically approved without user confirmation.

                    - `BetaManagedAgentsAlwaysAskPolicy object`

                      Tool calls require user confirmation before execution.

                    - `BetaManagedAgentsAutoPolicy object`

                      The server decides each tool call individually: it judges, from the tool, its input, and the session content so far, whether the call is safe to execute or high-risk, and evaluates it to allow when judged safe and to deny when judged high-risk. A call the server cannot reach a judgement on evaluates to ask, or for some causes to deny, for example when the organization is out of credits or has reached a spend limit.

              - `version: number`

                format: int32

            - `BetaManagedAgentsAdvisor object`

              Platform advisor roster entry: a model the session's primary thread may consult mid-turn.

              - `type: "advisor"`

              - `model: string`

                The advisor model id.

        - `BetaManagedAgentsSessionMultiagent20261001 object`

          Resolved multiagent configuration with three members, as copied to the `session` at creation.

          - `type: "multiagent_20261001"`

          - `advisor: BetaManagedAgentsMultiagentAdvisor`

            Whether the session's primary thread can consult an advisor model.

            - `BetaManagedAgentsMultiagentAdvisorEnabled object`

              The session's primary thread can consult `model` mid-turn.

              - `type: "enabled"`

              - `model: string`

                The advisor model id.

            - `BetaManagedAgentsMultiagentAdvisorDisabled object`

              The agent has no advisor.

              - `type: "disabled"`

          - `subagents: BetaManagedAgentsSessionMultiagentSubagents`

            Whether the agent can spawn session threads.

            - `BetaManagedAgentsSessionMultiagentSubagentsEnabled object`

              The agent can spawn session threads.

              - `type: "enabled"`

              - `inline_agents: BetaManagedAgentsMultiagentInlineAgents`

                Whether the agent can define inline agents, which are not saved, when it spawns session threads.

                - `BetaManagedAgentsMultiagentInlineAgentsEnabled object`

                  The agent can define inline agents.

                  - `type: "enabled"`

                - `BetaManagedAgentsMultiagentInlineAgentsDisabled object`

                  The agent cannot define inline agents.

                  - `type: "disabled"`

              - `predefined_agents: array of BetaManagedAgentsSessionThreadAgent`

                Full `agent` definitions of the predefined agents, which are saved agents that this agent can spawn as session threads.

                - `type: "agent"`

                - `id: string`

                - `description: string or null`

                - `execution_identity: BetaManagedAgentsExecutionIdentity`

                  Execution principal snapshotted from the agent at session creation. Always present; `{"type": "service_account"}` when runs carry no customer-named principal.

                - `mcp_servers: array of BetaManagedAgentsMCPServerURLDefinition`

                - `model: BetaManagedAgentsModelConfig`

                  Model identifier and configuration.

                - `name: string`

                - `skills: array of BetaManagedAgentsAnthropicSkill or BetaManagedAgentsCustomSkill`

                - `system: string or null`

                - `tools: array of BetaManagedAgentsAgentToolset20260401 or BetaManagedAgentsMCPToolset or BetaManagedAgentsCustomTool`

                - `version: number`

                  format: int32

            - `BetaManagedAgentsMultiagentSubagentsDisabled object`

              The agent cannot spawn session threads.

              - `type: "disabled"`

          - `workflows: BetaManagedAgentsSessionMultiagentWorkflows`

            Whether the agent can start workflow runs.

            - `BetaManagedAgentsSessionMultiagentWorkflowsEnabled object`

              The agent can start workflow runs.

              - `type: "enabled"`

              - `inline_agents: BetaManagedAgentsMultiagentInlineAgents`

                Whether a run's plan can define inline agents, which are not saved.

              - `predefined_agents: array of BetaManagedAgentsSessionThreadAgent`

                Full `agent` definitions of the predefined agents, which are saved agents that a run's plan can use.

                - `type: "agent"`

                - `id: string`

                - `description: string or null`

                - `execution_identity: BetaManagedAgentsExecutionIdentity`

                  Execution principal snapshotted from the agent at session creation. Always present; `{"type": "service_account"}` when runs carry no customer-named principal.

                - `mcp_servers: array of BetaManagedAgentsMCPServerURLDefinition`

                - `model: BetaManagedAgentsModelConfig`

                  Model identifier and configuration.

                - `name: string`

                - `skills: array of BetaManagedAgentsAnthropicSkill or BetaManagedAgentsCustomSkill`

                - `system: string or null`

                - `tools: array of BetaManagedAgentsAgentToolset20260401 or BetaManagedAgentsMCPToolset or BetaManagedAgentsCustomTool`

                - `version: number`

                  format: int32

            - `BetaManagedAgentsMultiagentWorkflowsDisabled object`

              The agent cannot start workflow runs.

              - `type: "disabled"`

      - `name: string`

      - `skills: array of BetaManagedAgentsAnthropicSkill or BetaManagedAgentsCustomSkill`

        - `BetaManagedAgentsAnthropicSkill object`

          A resolved Anthropic-managed skill.

        - `BetaManagedAgentsCustomSkill object`

          A resolved user-created custom skill.

      - `system: string or null`

      - `tools: array of BetaManagedAgentsAgentToolset20260401 or BetaManagedAgentsMCPToolset or BetaManagedAgentsCustomTool`

        - `BetaManagedAgentsAgentToolset20260401 object`

        - `BetaManagedAgentsMCPToolset object`

        - `BetaManagedAgentsCustomTool object`

          A custom tool as returned in API responses.

      - `version: number`

        format: int32

    - `budget: optional BetaManagedAgentsBudgetLimit or null`

      The session's budget after the update: the new budget when set or replaced, or null when the update removed it. Present only when the update changed the budget.

      - `type: "limit"`

      - `max_list_cost: BetaMonetaryAmount`

        Maximum list cost the session may accrue. List price is used regardless of any negotiated discount, so the cap fires at or before the actual charge.

        - `amount: string`

          Amount in minor units of the currency, as an integer decimal string with no leading zeros: "2500" is $25.00 and "50" is fifty cents. A string rather than a number so no float rounding is ever applied.

          maxLength: 19, pattern: ^(0|[1-9]\d*)$

        - `currency: BetaCurrency`

          Uppercase ISO-4217 currency code. `USD` is the only currency currently supported; the accepted set is closed and grows only when a new currency is priced.

    - `metadata: optional map[string]`

      The session's full metadata bag after the update. Present when the update set non-empty metadata; absent when metadata was unchanged or cleared to empty.

    - `title: optional string or null`

      The session's new title. Present only when the update changed it.

  - `BetaManagedAgentsSystemMessageEvent object`

    A mid-conversation system message event. Carries system-role content that is appended to the session as a `role: "system"` turn.

    - `type: "system.message"`

    - `id: string`

      Unique identifier for this event.

    - `content: array of BetaManagedAgentsSystemContentBlock`

      System content blocks. Text-only.

      - `type: "text"`

      - `text: string`

        The text content.

        minLength: 1

    - `processed_at: optional string or null`

      Timestamp when this system message was processed.

      format: date-time

  - `BetaManagedAgentsSessionUsageEvent object`

    Periodic snapshot of the session's cumulative usage and tracked list cost.

    - `type: "session.usage"`

    - `id: string`

      Unique identifier for this event.

    - `processed_at: string`

      Timestamp when the snapshot was taken.

      format: date-time

    - `usage: BetaManagedAgentsSessionUsageSnapshot`

      The session's cumulative usage at the snapshot time.

      - `active_seconds: optional number`

        Cumulative time in seconds during which the session had at least one thread in running status. Overlapping activity from concurrent threads is counted once. This is the duration the session's runtime cost is priced on.

        format: double

      - `cache_creation: optional BetaManagedAgentsCacheCreationUsage`

        Tokens used to create prompt cache entries, broken down by cache TTL.

        - `ephemeral_1h_input_tokens: optional number`

          Tokens used to create 1-hour ephemeral cache entries.

          format: int64

        - `ephemeral_5m_input_tokens: optional number`

          Tokens used to create 5-minute ephemeral cache entries.

          format: int64

      - `cache_read_input_tokens: optional number`

        Total tokens read from prompt cache.

        format: int64

      - `input_tokens: optional number`

        Total input tokens consumed across all turns.

        format: int64

      - `list_cost: optional BetaMonetaryAmount`

        Cumulative list cost of the session across all turns, priced at public list rates.

      - `output_tokens: optional number`

        Total output tokens generated across all turns.

        format: int64

      - `server_tool_use: optional BetaManagedAgentsServerToolUsage`

        Cumulative server-executed tool usage across all turns.

        - `web_fetch_requests: optional number`

          Number of server-executed web fetch requests.

          format: int32

        - `web_search_requests: optional number`

          Number of server-executed web search requests.

          format: int32

    - `budget: optional BetaManagedAgentsBudgetLimit or null`

      The session's configured budget at the snapshot time, or null when the session has no budget.

  - `BetaManagedAgentsWorkflowRunCreatedEvent object`

    A workflow run was created. A workflow run is background work that the session's agent starts. Emitted once per run, before the run's other `workflow_run.*` events.

    - `type: "workflow_run.created"`

    - `id: string`

      Unique identifier for this event.

    - `description: string or null`

      Description that the agent gave the run, passed on as written, or `null` if it gave none.

    - `name: string`

      Name that the agent gave the run, passed on as written, or a name that the server assigned.

    - `phases: array of BetaManagedAgentsWorkflowRunPhase`

      The phases that the run's plan declares, in the plan's order. Can be empty.

      - `id: string`

        Unique identifier for the phase.

      - `description: string or null`

        Description that the agent gave the phase, passed on as written, or `null` if it gave none.

      - `name: string`

        Name that the agent gave the phase, passed on as written.

    - `processed_at: string`

      Timestamp when this event was processed.

      format: date-time

    - `workflow_run_id: string`

      Identifier of the run. The same value is on all of the run's `workflow_run.*` events.

  - `BetaManagedAgentsWorkflowRunStatusEndedEvent object`

    A workflow run ended. Emitted once per run, as the last of the run's `workflow_run.*` events.

    - `type: "workflow_run.status_ended"`

    - `id: string`

      Unique identifier for this event.

    - `processed_at: string`

      Timestamp when this event was processed.

      format: date-time

    - `result: BetaManagedAgentsWorkflowRunResult`

      How the run ended.

      - `BetaManagedAgentsWorkflowRunResultCompleted object`

        The run's plan, a program that the agent wrote, finished. This does not say whether the work succeeded.

        - `type: "completed"`

      - `BetaManagedAgentsWorkflowRunResultErrorObject object`

        The run failed or reached its time limit.

        - `type: "error"`

        - `error: BetaManagedAgentsWorkflowRunErrorObject`

          Why the run did not finish.

          - `BetaManagedAgentsTimeoutWorkflowRunErrorObject object`

            The run reached its time limit.

            - `type: "timeout_error"`

            - `message: string`

              Short explanation written by the server. It never contains content from the run or its agents.

          - `BetaManagedAgentsProgramWorkflowRunErrorObject object`

            The plan, a program that the agent wrote, failed, or the server refused it.

            - `type: "program_error"`

            - `message: string`

              Short explanation written by the server. It never contains content from the run or its agents.

          - `BetaManagedAgentsUnknownWorkflowRunErrorObject object`

            A failure that has no type of its own.

            - `type: "unknown_error"`

            - `message: string`

              Short explanation written by the server. It never contains content from the run or its agents.

          - `BetaManagedAgentsThreadLimitWorkflowRunErrorObject object`

            The run exceeded the limit on the number of threads that a run can create.

            - `type: "thread_limit_error"`

            - `message: string`

              Short explanation written by the server. It never contains content from the run or its agents.

          - `BetaManagedAgentsMaxWorkflowRunsWorkflowRunErrorObject object`

            No run was created, because the session was at its limit of open workflow runs, which are runs that have not ended. Only `workflow_run.error` carries this type.

            - `type: "max_workflow_runs_error"`

            - `message: string`

              Short explanation written by the server. It never contains content from the run or its agents.

      - `BetaManagedAgentsWorkflowRunResultStopped object`

        The agent stopped the run.

        - `type: "stopped"`

    - `workflow_run_id: string`

      Identifier of the run. The same value is on all of the run's `workflow_run.*` events.

  - `BetaManagedAgentsWorkflowRunPhaseStartedEvent object`

    A workflow run's plan entered a phase.

    - `type: "workflow_run.phase_started"`

    - `id: string`

      Unique identifier for this event.

    - `processed_at: string`

      Timestamp when this event was processed.

      format: date-time

    - `workflow_run_id: string`

      Identifier of the run. The same value is on all of the run's `workflow_run.*` events.

    - `workflow_run_phase_id: string`

      Identifier of the phase, as in `phases` on the run's `workflow_run.created` event.

  - `BetaManagedAgentsWorkflowRunPhaseEndedEvent object`

    A workflow run's plan left a phase, or the run's end closed it. Emitted once for every `workflow_run.phase_started` event, before the run's `workflow_run.status_ended` event. The event does not say whether the plan finished the phase's work, or why it left.

    - `type: "workflow_run.phase_ended"`

    - `id: string`

      Unique identifier for this event.

    - `phase_started_id: string`

      Identifier of the `workflow_run.phase_started` event that opened the phase.

    - `processed_at: string`

      Timestamp when this event was processed.

      format: date-time

    - `workflow_run_id: string`

      Identifier of the run. The same value is on all of the run's `workflow_run.*` events.

    - `workflow_run_phase_id: string`

      Identifier of the phase, as in `phases` on the run's `workflow_run.created` event.

  - `BetaManagedAgentsWorkflowRunStatusRunningEvent object`

    A workflow run is running. Emitted when the run starts to execute, and each time it resumes after being idle. A run that starts idle emits `workflow_run.status_idle` first.

    - `type: "workflow_run.status_running"`

    - `id: string`

      Unique identifier for this event.

    - `processed_at: string`

      Timestamp when this event was processed.

      format: date-time

    - `workflow_run_id: string`

      Identifier of the run. The same value is on all of the run's `workflow_run.*` events.

  - `BetaManagedAgentsWorkflowRunStatusIdleEvent object`

    A workflow run is idle. Emitted each time the run goes idle, whatever the cause. If the run ends while idle, no `workflow_run.status_running` comes between this event and its `workflow_run.status_ended`.

    - `type: "workflow_run.status_idle"`

    - `id: string`

      Unique identifier for this event.

    - `processed_at: string`

      Timestamp when this event was processed.

      format: date-time

    - `workflow_run_id: string`

      Identifier of the run. The same value is on all of the run's `workflow_run.*` events.

  - `BetaManagedAgentsWorkflowRunErrorEvent object`

    A workflow run met an error, or an error kept a run from being created. A run that ends with a `result.type` of `error` emits this event before its `workflow_run.status_ended`, with the same `error`.

    - `type: "workflow_run.error"`

    - `id: string`

      Unique identifier for this event.

    - `error: BetaManagedAgentsWorkflowRunErrorObject`

      Why the run did not finish, or was not created.

    - `processed_at: string`

      Timestamp when this event was processed.

      format: date-time

    - `workflow_run_id: string or null`

      Identifier of the run that met the error, or `null` when the error kept a run from being created.

- `next_page: optional string or null`

  Opaque cursor for the next page. Null when no more results.

### Example

```bash
curl https://api.anthropic.com/v1/sessions/$SESSION_ID/threads/$THREAD_ID/events \
    -H 'anthropic-version: 2026-10-21' \
    -H 'anthropic-beta: managed-agents-2026-04-01' \
    -H "Authorization: Bearer $ANTHROPIC_API_KEY"
```

#### Response (200)

```json
{
  "data": [
    {
      "id": "sevt_011CZkZGPp1iBcp4kaQSihUm",
      "content": [
        {
          "text": "Where is my order #1234?",
          "type": "text"
        }
      ],
      "type": "user.message",
      "processed_at": "2026-03-15T10:00:00Z"
    },
    {
      "id": "sevt_011CZkZHPq1jCdq5mbRTjiVn",
      "content": [
        {
          "text": "Let me look up order #1234 for you.",
          "type": "text"
        }
      ],
      "processed_at": "2026-03-15T10:00:00Z",
      "type": "agent.message"
    }
  ],
  "next_page": "page_MjAyNS0wNS0xNFQwMDowMDowMFo="
}
```

### Example (Claude Platform on AWS)

```bash
curl https://aws-external-anthropic.$AWS_REGION.api.aws/v1/sessions/$SESSION_ID/threads/$THREAD_ID/events \
    -H 'anthropic-version: 2026-10-21' \
    -H 'anthropic-beta: managed-agents-2026-04-01' \
    --aws-sigv4 "aws:amz:$AWS_REGION:aws-external-anthropic" \
    --user "$AWS_ACCESS_KEY_ID:$AWS_SECRET_ACCESS_KEY" \
    -H "x-amz-security-token: $AWS_SESSION_TOKEN" \
    -H "anthropic-workspace-id: $ANTHROPIC_AWS_WORKSPACE_ID"
```

### Example (Google Cloud, Anthropic managed)

```bash
curl https://claude.googleapis.com/v1/projects/$ANTHROPIC_GOOGLE_CLOUD_PROJECT/locations/global/workspaces/$ANTHROPIC_GOOGLE_CLOUD_WORKSPACE_ID/invoke/v1/sessions/$SESSION_ID/threads/$THREAD_ID/events \
    -H 'anthropic-version: 2026-10-21' \
    -H 'anthropic-beta: managed-agents-2026-04-01' \
    -H "Authorization: Bearer $(gcloud auth application-default print-access-token)"
```

## Stream Session Thread Events

**GET** `/v1/sessions/{session_id}/threads/{thread_id}/stream`

Stream Session Thread Events

### Path parameters

- `session_id: string`

- `thread_id: string`

### Query parameters

- `"event_deltas[]": optional array of BetaManagedAgentsDeltaType`

  When set, this connection also receives streaming deltas (`event_start`, `event_delta`) while an event is being produced, before the event itself arrives. Deltas are best-effort; when the final event is produced it carries the complete content. A model request that ends early (an error or interrupt) produces no final event — its terminal `span.model_request_end` closes the preview. Accepts one or more event types to preview and may be repeated: `agent.message` streams `content_delta` fragments; `agent.thinking` is start-only — a signal that the agent has begun extended thinking, concluded by the `agent.thinking` event itself. Only previews of the requested event types are sent.

  - `"agent.message"`

  - `"agent.thinking"`

### Headers

- `"anthropic-version": optional string`

  The version of the Claude API you want to use.

  Read more about versioning and our version history [here](https://platform.claude.com/docs/en/api/versioning?sdk=http).

- `"anthropic-beta": optional array of AnthropicBeta`

  This endpoint is in beta: requests must send `managed-agents-2026-04-01` in this header.

  - `string`

  - `"computer-use-2024-10-22"`

  - `"computer-use-2025-01-24"`

  - `"output-128k-2025-02-19"`

  - `"mcp-client-2025-04-04"`

  - `"mcp-client-2025-11-20"`

  - `"dev-full-thinking-2025-05-14"`

  - `"interleaved-thinking-2025-05-14"`

  - `"code-execution-2025-05-22"`

  - `"context-1m-2025-08-07"`

  - `"context-management-2025-06-27"`

  - `"model-context-window-exceeded-2025-08-26"`

  - `"fast-mode-2026-02-01"`

  - `"output-300k-2026-03-24"`

  - `"user-profiles-2026-03-24"`

  - `"user-profiles-2026-08-18"`

  - `"user-profiles-2026-09-04"`

  - `"advisor-tool-2026-03-01"`

  - `"managed-agents-2026-04-01"`

  - `"dreaming-2026-04-21"`

  - `"thinking-token-count-2026-05-13"`

  - `"server-side-fallback-2026-06-01"`

  - `"server-side-fallback-2026-07-01"`

  - `"fallback-credit-2026-06-01"`

  - `"fallback-credit-2026-07-01"`

  - `"agent-memory-2026-07-22"`

  - `"mid-conversation-tool-changes-2026-07-01"`

  - `"compact-2026-01-12"`

  - `"computer-use-2025-11-24"`

  - `"mcp-tunnels-2026-06-22"`

  - `"structured-outputs-2025-11-13"`

  - `"task-budgets-2026-03-13"`

  - `"thinking-display-updates-2026-08-18"`

  - `"mid-conversation-output-config-2026-07-01"`

  - `"thinking-binding-controls-2026-08-01"`

  - `"mid-conversation-system-clear-at-2026-08-21"`

  - `"compact-2026-09-04"`

  - `"inline-tools-2026-09-15"`

  - `"mcp-client-2026-09-15"`

  - `"ce-plugins-2026-09-01"`

  - `"spend-limit-reads-2026-09-26"`

  - `"telemetry-destinations-2026-08-11"`

  - `"webhooks-2026-10-07"`

  - `"admin-user-sign-out-2026-10-08"`

  - `"message-threads-2026-08-12"`

  - `"analytics-usage-cost-2026-08-24"`

  - `"experimental-claude-tag-2026-10-21"`

  - `"admin-ip-allowlist-2026-10-22"`

  - `"ce-claude-code-managed-settings-2026-10-06"`

  - `"ce-connectors-2026-09-16"`

  - `"ce-project-tags-2026-10-09"`

  - `"efs-2026-10-01"`

  - `"google-managed-data-controls-2026-09-01"`

  - `"mcp-client-2026-11-21"`

  - `"platform-efs-attestation-2026-11-05"`

  - `"resumption-2026-10-08"`

  - `"thinking-display-titles-2026-12-01"`

  - `"user-profiles-billing-2026-10-01"`

- `"anthropic-workspace-id": optional string`

  Optional header to select the Workspace for this request. The value is a Workspace ID (for example, `wrkspc_011CZkZaBF1tNoB5wlCeusgy`).

  Only needed for credentials that can act on more than one Workspace. A credential that belongs to a specific Workspace may omit it; if sent, it must match that Workspace.

### Returns

- `BetaManagedAgentsStreamSessionThreadEvents = BetaManagedAgentsUserMessageEvent or BetaManagedAgentsUserInterruptEvent or BetaManagedAgentsUserToolConfirmationEvent or 41 more`

  Server-sent event in a single thread's stream.

  - `BetaManagedAgentsUserMessageEvent object`

    A user message event in the session conversation.

    - `type: "user.message"`

    - `id: string`

      Unique identifier for this event.

    - `content: array of BetaManagedAgentsTextBlock or BetaManagedAgentsImageBlock or BetaManagedAgentsDocumentBlock or BetaManagedAgentsRedactedBlock`

      Array of content blocks comprising the user message.

      - `BetaManagedAgentsTextBlock object`

        Regular text content.

        - `type: "text"`

        - `text: string`

          The text content.

          minLength: 1

      - `BetaManagedAgentsImageBlock object`

        Image content specified directly as base64 data or as a reference via a URL.

        - `type: "image"`

        - `source: BetaManagedAgentsBase64ImageSource or BetaManagedAgentsURLImageSource or BetaManagedAgentsFileImageSource`

          The source of the image data.

          - `BetaManagedAgentsBase64ImageSource object`

            Base64-encoded image data.

            - `type: "base64"`

            - `data: string`

              Base64-encoded image data.

              minLength: 1

            - `media_type: string`

              MIME type of the image (e.g., "image/png", "image/jpeg", "image/gif", "image/webp").

              minLength: 1

          - `BetaManagedAgentsURLImageSource object`

            Image referenced by URL.

            - `type: "url"`

            - `url: string`

              URL of the image to fetch.

              minLength: 1

          - `BetaManagedAgentsFileImageSource object`

            Image referenced by file ID.

            - `type: "file"`

            - `file_id: string`

              ID of a previously uploaded file.

              minLength: 1

      - `BetaManagedAgentsDocumentBlock object`

        Document content, either specified directly as base64 data, as text, or as a reference via a URL.

        - `type: "document"`

        - `source: BetaManagedAgentsBase64DocumentSource or BetaManagedAgentsPlainTextDocumentSource or BetaManagedAgentsURLDocumentSource or BetaManagedAgentsFileDocumentSource`

          The source of the document data.

          - `BetaManagedAgentsBase64DocumentSource object`

            Base64-encoded document data.

            - `type: "base64"`

            - `data: string`

              Base64-encoded document data.

              minLength: 1

            - `media_type: string`

              MIME type of the document (e.g., "application/pdf").

              minLength: 1

          - `BetaManagedAgentsPlainTextDocumentSource object`

            Plain text document content.

            - `type: "text"`

            - `data: string`

              The plain text content.

              minLength: 1

            - `media_type: "text/plain"`

              MIME type of the text content. Must be "text/plain".

          - `BetaManagedAgentsURLDocumentSource object`

            Document referenced by URL.

            - `type: "url"`

            - `url: string`

              URL of the document to fetch.

              minLength: 1

          - `BetaManagedAgentsFileDocumentSource object`

            Document referenced by file ID.

            - `type: "file"`

            - `file_id: string`

              ID of a previously uploaded file.

              minLength: 1

        - `context: optional string or null`

          Additional context about the document for the model.

        - `title: optional string or null`

          The title of the document.

      - `BetaManagedAgentsRedactedBlock object`

        Placeholder for content withheld by Anthropic model policy.

        - `type: "redacted"`

    - `processed_at: optional string or null`

      Timestamp when the agent finished processing this message.

      format: date-time

  - `BetaManagedAgentsUserInterruptEvent object`

    An interrupt event that pauses agent execution and returns control to the user.

    - `type: "user.interrupt"`

    - `id: string`

      Unique identifier for this event.

    - `processed_at: optional string or null`

      Timestamp when the interrupt was processed.

      format: date-time

    - `session_thread_id: optional string or null`

      If absent, interrupts every non-archived thread in a multiagent session (or the primary alone in a single-agent session). If present, interrupts only the named thread.

  - `BetaManagedAgentsUserToolConfirmationEvent object`

    A tool confirmation event that approves or denies a pending tool execution.

    - `type: "user.tool_confirmation"`

    - `id: string`

      Unique identifier for this event.

    - `result: "allow" or "deny"`

      The confirmation result: 'allow' or 'deny'.

      - `"allow"`

      - `"deny"`

    - `tool_use_id: string`

      The id of the `agent.tool_use`, `agent.mcp_tool_use` or `agent.custom_tool_use` event this confirmation answers. That event has `evaluated_permission` `ask`. A `session.status_idle` [event's](https://platform.claude.com/docs/en/api/beta/sessions/events/list?sdk=http#beta_managed_agents_session_requires_action.event_ids) `stop_reason.event_ids` field can also list the id, but that event can come much later, or never.

    - `deny_message: optional string or null`

      Optional message providing context for a 'deny' decision. Only allowed when result is 'deny'.

      maxLength: 10000

    - `processed_at: optional string or null`

      Timestamp when the confirmation was processed.

      format: date-time

    - `session_thread_id: optional string or null`

      Set by the server to the subagent thread this confirmation was routed to. Omitted when it was routed to the primary thread.

  - `BetaManagedAgentsUserCustomToolResultEvent object`

    Event sent by the client providing the result of a custom tool execution.

    - `type: "user.custom_tool_result"`

    - `id: string`

      Unique identifier for this event.

    - `custom_tool_use_id: string`

      The id of the `agent.custom_tool_use` event this result corresponds to. A `session.status_idle` [event's](https://platform.claude.com/docs/en/api/beta/sessions/events/list?sdk=http#beta_managed_agents_session_requires_action.event_ids) `stop_reason.event_ids` field can also list the id, but that event can come much later, or never.

    - `content: optional array of BetaManagedAgentsTextBlock or BetaManagedAgentsImageBlock or BetaManagedAgentsDocumentBlock or BetaManagedAgentsSearchResultBlock`

      The result content returned by the tool.

      - `BetaManagedAgentsTextBlock object`

        Regular text content.

      - `BetaManagedAgentsImageBlock object`

        Image content specified directly as base64 data or as a reference via a URL.

      - `BetaManagedAgentsDocumentBlock object`

        Document content, either specified directly as base64 data, as text, or as a reference via a URL.

      - `BetaManagedAgentsSearchResultBlock object`

        A block containing a web search result.

        - `type: "search_result"`

        - `citations: BetaManagedAgentsSearchResultCitations`

          Citation settings for this search result.

          - `enabled: boolean`

            Whether citations are enabled for this search result.

        - `content: array of BetaManagedAgentsSearchResultContent`

          Array of text content blocks from the search result.

          - `type: "text"`

          - `text: string`

            The text content.

            minLength: 1

        - `source: string`

          The URL source of the search result.

          minLength: 1

        - `title: string`

          The title of the search result.

          minLength: 1

    - `is_error: optional boolean or null`

      Whether the tool execution resulted in an error.

    - `processed_at: optional string or null`

      Timestamp when this result was processed.

      format: date-time

    - `session_thread_id: optional string or null`

      Set by the server to the subagent thread this result was routed to. Omitted when it was routed to the primary thread.

  - `BetaManagedAgentsAgentCustomToolUseEvent object`

    Event emitted when the agent calls a custom tool. When `evaluated_permission` is present, act on it as soon as this event arrives, without waiting for `session.status_idle`: on `allow`, run the tool and send `user.custom_tool_result`; on `ask`, send `user.tool_confirmation`; on `deny`, do not run the tool. The session stays `running` while it has other work to do, so an idle event for this call can come much later, or never. When `evaluated_permission` is absent, no decision is shown and the server may have refused the call: run it only once a `session.status_idle` lists its id in `stop_reason.event_ids`, even if that takes a long time or never happens. In either case, the server can close a call before the client answers it, for example at an interrupt: a result for this event's id that the client did not send then appears on the thread that made the call. The call is then over: do not start the tool, stop it if it is running, and send nothing more for this id.

    - `type: "agent.custom_tool_use"`

    - `id: string`

      Unique identifier for this event.

    - `input: map[unknown]`

      Input parameters for the tool call.

    - `name: string`

      Name of the custom tool being called.

    - `processed_at: string`

      Timestamp when this tool use was processed.

      format: date-time

    - `evaluated_permission: optional BetaManagedAgentsAgentEvaluatedPermission`

      The server's permission decision for this call. allow: the call waits for the client to run the tool and send `user.custom_tool_result`. ask: the call waits for a `user.tool_confirmation` naming this event's id; if the client allows the call, it then runs the tool and sends `user.custom_tool_result` for the same id, and no new `agent.custom_tool_use` event comes for it. deny: the call is not for the client to run; the server closes it with an error result itself, and any result the client sends for this id has no effect. Can be absent, for example on events recorded before custom tools carried a permission policy. An absent value is not a decision, and the server may have refused the call: run such a call only once a `session.status_idle` lists its id in `stop_reason.event_ids`. If `evaluated_permission` is present, do not wait for an idle event.

      - `"allow"`

      - `"ask"`

      - `"deny"`

    - `evaluation: optional BetaManagedAgentsAgentToolEvaluation`

      Which resolved permission_policy produced evaluated_permission: always_allow, always_ask, or auto (with the server's per-invocation judgement). Absent when evaluated_permission is absent, and when the server refused the call before any policy applied (for example, the tool was removed from the session); such a refusal has evaluated_permission deny.

      - `BetaManagedAgentsAgentToolEvaluationAlwaysAllow object`

        The resolved permission_policy was always_allow; accompanies evaluated_permission "allow".

        - `type: "always_allow"`

      - `BetaManagedAgentsAgentToolEvaluationAlwaysAsk object`

        The resolved permission_policy was always_ask; accompanies evaluated_permission "ask".

        - `type: "always_ask"`

      - `BetaManagedAgentsAgentToolEvaluationAuto object`

        The resolved permission_policy was auto: the server judged this invocation individually.

        - `type: "auto"`

        - `evaluated_permission: BetaManagedAgentsAgentAutoEvaluatedPermission`

          The server's judgement for this invocation.

          - `BetaManagedAgentsAgentAutoEvaluatedPermissionAllow object`

            The server judged the invocation safe to execute without client approval.

            - `type: "allow"`

          - `BetaManagedAgentsAgentAutoEvaluatedPermissionAsk object`

            The server reached no judgement; the invocation is held for client approval.

            - `type: "ask"`

            - `reason_code: string`

              The judgement's grounds in registry-bound terms, for client branching and audit rather than end-user display. Open registry; currently "indeterminate" (no judgement was reached). Clients must tolerate values outside this set.

              maxLength: 64

          - `BetaManagedAgentsAgentAutoEvaluatedPermissionDeny object`

            The server judged the invocation high-risk, or reached no judgement and did not hold it for client approval (for example, because the organization is out of credits or has reached a spend limit): it is not executed, and an error tool result is appended in its place.

            - `type: "deny"`

            - `reason_code: string`

              The judgement's grounds in registry-bound terms. Open registry; currently "high_risk" (judged high-risk; the call does not run) and "indeterminate" (no judgement was reached; the call does not run). Clients must tolerate values outside this set.

              maxLength: 64

    - `session_thread_id: optional string or null`

      When set, this event was cross-posted from a subagent's thread to surface its custom tool use on the primary thread's stream. Empty on the thread's own events. Informational only: the server routes the matching `user.custom_tool_result` by `custom_tool_use_id`, so clients do not send it back.

  - `BetaManagedAgentsAgentMessageEvent object`

    An agent response event in the session conversation.

    - `type: "agent.message"`

    - `id: string`

      Unique identifier for this event.

    - `content: array of BetaManagedAgentsTextBlock or BetaManagedAgentsRedactedBlock`

      Array of text blocks comprising the agent response.

      - `BetaManagedAgentsTextBlock object`

        Regular text content.

      - `BetaManagedAgentsRedactedBlock object`

        Placeholder for content withheld by Anthropic model policy.

    - `processed_at: string`

      Timestamp when this response was generated.

      format: date-time

  - `BetaManagedAgentsAgentThinkingEvent object`

    Indicates the agent is making forward progress via extended thinking. A progress signal, not a content carrier.

    - `type: "agent.thinking"`

    - `id: string`

      Unique identifier for this event.

    - `processed_at: string`

      Timestamp when this thinking was produced.

      format: date-time

  - `BetaManagedAgentsAgentMCPToolUseEvent object`

    Event emitted when the agent invokes a tool provided by an MCP server.

    - `type: "agent.mcp_tool_use"`

    - `id: string`

      Unique identifier for this event.

    - `input: map[unknown]`

      Input parameters for the tool call.

    - `mcp_server_name: string`

      Name of the MCP server providing the tool.

    - `name: string`

      Name of the MCP tool being used.

    - `processed_at: string`

      Timestamp when this event was processed.

      format: date-time

    - `evaluated_permission: optional BetaManagedAgentsAgentEvaluatedPermission`

      The evaluated permission policy for this tool invocation.

    - `evaluation: optional BetaManagedAgentsAgentToolEvaluation`

      Which resolved permission_policy produced evaluated_permission: always_allow, always_ask, or auto (with the server's per-invocation judgement). Absent only when the server refused the call before any policy applied (for example, the named tool is not enabled in the session); such a refusal has evaluated_permission deny. An event recorded before this field existed reads as the arm its evaluated_permission implies (always_allow for allow, always_ask for ask).

    - `session_thread_id: optional string or null`

      When set, this event was cross-posted from a subagent's thread to surface its permission request on the primary thread's stream. Empty on the thread's own events. Informational only: the server routes the matching `user.tool_confirmation` by `tool_use_id`, so clients do not send it back.

  - `BetaManagedAgentsAgentMCPToolResultEvent object`

    Event representing the result of an MCP tool execution.

    - `type: "agent.mcp_tool_result"`

    - `id: string`

      Unique identifier for this event.

    - `mcp_tool_use_id: string`

      The id of the `agent.mcp_tool_use` event this result corresponds to.

    - `processed_at: string`

      Timestamp when this event was processed.

      format: date-time

    - `content: optional array of BetaManagedAgentsTextBlock or BetaManagedAgentsImageBlock or BetaManagedAgentsDocumentBlock or BetaManagedAgentsSearchResultBlock`

      The result content returned by the tool.

      - `BetaManagedAgentsTextBlock object`

        Regular text content.

      - `BetaManagedAgentsImageBlock object`

        Image content specified directly as base64 data or as a reference via a URL.

      - `BetaManagedAgentsDocumentBlock object`

        Document content, either specified directly as base64 data, as text, or as a reference via a URL.

      - `BetaManagedAgentsSearchResultBlock object`

        A block containing a web search result.

    - `is_error: optional boolean or null`

      Whether the tool execution resulted in an error.

  - `BetaManagedAgentsAgentToolUseEvent object`

    Event emitted when the agent invokes a built-in agent tool.

    - `type: "agent.tool_use"`

    - `id: string`

      Unique identifier for this event.

    - `input: map[unknown]`

      Input parameters for the tool call.

    - `name: string`

      Name of the agent tool being used.

    - `processed_at: string`

      Timestamp when this event was processed.

      format: date-time

    - `evaluated_permission: optional BetaManagedAgentsAgentEvaluatedPermission`

      The evaluated permission policy for this tool invocation.

    - `evaluation: optional BetaManagedAgentsAgentToolEvaluation`

      Which resolved permission_policy produced evaluated_permission: always_allow, always_ask, or auto (with the server's per-invocation judgement). Absent only when the server refused the call before any policy applied (for example, the named tool is not enabled in the session); such a refusal has evaluated_permission deny. An event recorded before this field existed reads as the arm its evaluated_permission implies (always_allow for allow, always_ask for ask).

    - `session_thread_id: optional string or null`

      When set, this event was cross-posted from a subagent's thread to surface its permission request on the primary thread's stream. Empty on the thread's own events. Informational only: the server routes the matching `user.tool_confirmation` or `user.tool_result` by `tool_use_id`, so clients do not send it back.

  - `BetaManagedAgentsAgentToolResultEvent object`

    Event representing the result of an agent tool execution.

    - `type: "agent.tool_result"`

    - `id: string`

      Unique identifier for this event.

    - `processed_at: string`

      Timestamp when this event was processed.

      format: date-time

    - `tool_use_id: string`

      The id of the `agent.tool_use` event this result corresponds to.

    - `content: optional array of BetaManagedAgentsTextBlock or BetaManagedAgentsImageBlock or BetaManagedAgentsDocumentBlock or BetaManagedAgentsSearchResultBlock`

      The result content returned by the tool.

      - `BetaManagedAgentsTextBlock object`

        Regular text content.

      - `BetaManagedAgentsImageBlock object`

        Image content specified directly as base64 data or as a reference via a URL.

      - `BetaManagedAgentsDocumentBlock object`

        Document content, either specified directly as base64 data, as text, or as a reference via a URL.

      - `BetaManagedAgentsSearchResultBlock object`

        A block containing a web search result.

    - `is_error: optional boolean or null`

      Whether the tool execution resulted in an error.

  - `BetaManagedAgentsAgentThreadMessageReceivedEvent object`

    Delivery event written to the target thread's input stream when an agent-to-agent message arrives.

    - `type: "agent.thread_message_received"`

    - `id: string`

      Unique identifier for this event.

    - `content: array of BetaManagedAgentsTextBlock or BetaManagedAgentsImageBlock or BetaManagedAgentsDocumentBlock or BetaManagedAgentsRedactedBlock`

      Message content blocks.

      - `BetaManagedAgentsTextBlock object`

        Regular text content.

      - `BetaManagedAgentsImageBlock object`

        Image content specified directly as base64 data or as a reference via a URL.

      - `BetaManagedAgentsDocumentBlock object`

        Document content, either specified directly as base64 data, as text, or as a reference via a URL.

      - `BetaManagedAgentsRedactedBlock object`

        Placeholder for content withheld by Anthropic model policy.

    - `from_session_thread_id: string`

      Public `sthr_` ID of the thread that sent the message.

    - `processed_at: string`

      Timestamp when the message was received.

      format: date-time

    - `from_agent_name: optional string or null`

      Name of the callable agent this message came from. Absent when received from the primary agent.

  - `BetaManagedAgentsAgentThreadMessageSentEvent object`

    Observability event emitted to the sender's output stream when an agent-to-agent message is sent.

    - `type: "agent.thread_message_sent"`

    - `id: string`

      Unique identifier for this event.

    - `content: array of BetaManagedAgentsTextBlock or BetaManagedAgentsImageBlock or BetaManagedAgentsDocumentBlock or BetaManagedAgentsRedactedBlock`

      Message content blocks.

      - `BetaManagedAgentsTextBlock object`

        Regular text content.

      - `BetaManagedAgentsImageBlock object`

        Image content specified directly as base64 data or as a reference via a URL.

      - `BetaManagedAgentsDocumentBlock object`

        Document content, either specified directly as base64 data, as text, or as a reference via a URL.

      - `BetaManagedAgentsRedactedBlock object`

        Placeholder for content withheld by Anthropic model policy.

    - `processed_at: string`

      Timestamp when the message was sent.

      format: date-time

    - `to_session_thread_id: string`

      Public `sthr_` ID of the thread the message was sent to.

    - `to_agent_name: optional string or null`

      Name of the callable agent this message was sent to. Absent when sent to the primary agent.

  - `BetaManagedAgentsAgentThreadContextCompactedEvent object`

    Indicates that context compaction (summarization) occurred during the session.

    - `type: "agent.thread_context_compacted"`

    - `id: string`

      Unique identifier for this event.

    - `processed_at: string`

      Timestamp when compaction was processed.

      format: date-time

  - `BetaManagedAgentsSessionErrorEvent object`

    An error event indicating a problem occurred during session execution.

    - `type: "session.error"`

    - `id: string`

      Unique identifier for this event.

    - `error: BetaManagedAgentsUnknownErrorObject or BetaManagedAgentsModelOverloadedErrorObject or BetaManagedAgentsModelRateLimitedErrorObject or 17 more`

      - `BetaManagedAgentsUnknownErrorObject object`

        An unknown or unexpected error occurred during session execution. A fallback variant; clients that don't recognize a new error code can match on `retry_status` and `message` alone.

        - `type: "unknown_error"`

        - `message: string`

          Human-readable error description.

        - `retry_status: BetaManagedAgentsRetryStatusRetrying or BetaManagedAgentsRetryStatusExhausted or BetaManagedAgentsRetryStatusTerminal`

          What the client should do next.

          - `BetaManagedAgentsRetryStatusRetrying object`

            The server is retrying automatically. Client should wait; the same error type may fire again as retrying, then once as exhausted when the retry budget runs out.

            - `type: "retrying"`

          - `BetaManagedAgentsRetryStatusExhausted object`

            This turn is dead and the session returns to idle. Client may send a new prompt. User messages that the agent has not yet read stay queued for a later turn. If the session has `async_tools` enabled, it can stay `running` with no time limit. The client can send a new prompt before it goes idle, which can end open tool calls. It can also go idle with `requires_action` if a tool call still waits on the client.

            - `type: "exhausted"`

          - `BetaManagedAgentsRetryStatusTerminal object`

            The session encountered a terminal error and will transition to `terminated` state.

            - `type: "terminal"`

      - `BetaManagedAgentsModelOverloadedErrorObject object`

        The model is currently overloaded. Emitted after automatic retries are exhausted.

        - `type: "model_overloaded_error"`

        - `message: string`

          Human-readable error description.

        - `retry_status: BetaManagedAgentsRetryStatusRetrying or BetaManagedAgentsRetryStatusExhausted or BetaManagedAgentsRetryStatusTerminal`

          What the client should do next.

          - `BetaManagedAgentsRetryStatusRetrying object`

            The server is retrying automatically. Client should wait; the same error type may fire again as retrying, then once as exhausted when the retry budget runs out.

          - `BetaManagedAgentsRetryStatusExhausted object`

            This turn is dead and the session returns to idle. Client may send a new prompt. User messages that the agent has not yet read stay queued for a later turn. If the session has `async_tools` enabled, it can stay `running` with no time limit. The client can send a new prompt before it goes idle, which can end open tool calls. It can also go idle with `requires_action` if a tool call still waits on the client.

          - `BetaManagedAgentsRetryStatusTerminal object`

            The session encountered a terminal error and will transition to `terminated` state.

      - `BetaManagedAgentsModelRateLimitedErrorObject object`

        The model request was rate-limited.

        - `type: "model_rate_limited_error"`

        - `message: string`

          Human-readable error description.

        - `retry_status: BetaManagedAgentsRetryStatusRetrying or BetaManagedAgentsRetryStatusExhausted or BetaManagedAgentsRetryStatusTerminal`

          What the client should do next.

          - `BetaManagedAgentsRetryStatusRetrying object`

            The server is retrying automatically. Client should wait; the same error type may fire again as retrying, then once as exhausted when the retry budget runs out.

          - `BetaManagedAgentsRetryStatusExhausted object`

            This turn is dead and the session returns to idle. Client may send a new prompt. User messages that the agent has not yet read stay queued for a later turn. If the session has `async_tools` enabled, it can stay `running` with no time limit. The client can send a new prompt before it goes idle, which can end open tool calls. It can also go idle with `requires_action` if a tool call still waits on the client.

          - `BetaManagedAgentsRetryStatusTerminal object`

            The session encountered a terminal error and will transition to `terminated` state.

      - `BetaManagedAgentsModelRequestFailedErrorObject object`

        A model request failed for a reason other than overload or rate-limiting.

        - `type: "model_request_failed_error"`

        - `message: string`

          Human-readable error description.

        - `retry_status: BetaManagedAgentsRetryStatusRetrying or BetaManagedAgentsRetryStatusExhausted or BetaManagedAgentsRetryStatusTerminal`

          What the client should do next.

          - `BetaManagedAgentsRetryStatusRetrying object`

            The server is retrying automatically. Client should wait; the same error type may fire again as retrying, then once as exhausted when the retry budget runs out.

          - `BetaManagedAgentsRetryStatusExhausted object`

            This turn is dead and the session returns to idle. Client may send a new prompt. User messages that the agent has not yet read stay queued for a later turn. If the session has `async_tools` enabled, it can stay `running` with no time limit. The client can send a new prompt before it goes idle, which can end open tool calls. It can also go idle with `requires_action` if a tool call still waits on the client.

          - `BetaManagedAgentsRetryStatusTerminal object`

            The session encountered a terminal error and will transition to `terminated` state.

      - `BetaManagedAgentsMCPConnectionFailedErrorObject object`

        Failed to connect to an MCP server.

        - `type: "mcp_connection_failed_error"`

        - `mcp_server_name: string`

          Name of the MCP server that failed to connect.

        - `message: string`

          Human-readable error description.

        - `retry_status: BetaManagedAgentsRetryStatusRetrying or BetaManagedAgentsRetryStatusExhausted or BetaManagedAgentsRetryStatusTerminal`

          What the client should do next.

          - `BetaManagedAgentsRetryStatusRetrying object`

            The server is retrying automatically. Client should wait; the same error type may fire again as retrying, then once as exhausted when the retry budget runs out.

          - `BetaManagedAgentsRetryStatusExhausted object`

            This turn is dead and the session returns to idle. Client may send a new prompt. User messages that the agent has not yet read stay queued for a later turn. If the session has `async_tools` enabled, it can stay `running` with no time limit. The client can send a new prompt before it goes idle, which can end open tool calls. It can also go idle with `requires_action` if a tool call still waits on the client.

          - `BetaManagedAgentsRetryStatusTerminal object`

            The session encountered a terminal error and will transition to `terminated` state.

      - `BetaManagedAgentsMCPAuthenticationFailedErrorObject object`

        Authentication to an MCP server failed.

        - `type: "mcp_authentication_failed_error"`

        - `mcp_server_name: string`

          Name of the MCP server that failed authentication.

        - `message: string`

          Human-readable error description.

        - `retry_status: BetaManagedAgentsRetryStatusRetrying or BetaManagedAgentsRetryStatusExhausted or BetaManagedAgentsRetryStatusTerminal`

          What the client should do next.

          - `BetaManagedAgentsRetryStatusRetrying object`

            The server is retrying automatically. Client should wait; the same error type may fire again as retrying, then once as exhausted when the retry budget runs out.

          - `BetaManagedAgentsRetryStatusExhausted object`

            This turn is dead and the session returns to idle. Client may send a new prompt. User messages that the agent has not yet read stay queued for a later turn. If the session has `async_tools` enabled, it can stay `running` with no time limit. The client can send a new prompt before it goes idle, which can end open tool calls. It can also go idle with `requires_action` if a tool call still waits on the client.

          - `BetaManagedAgentsRetryStatusTerminal object`

            The session encountered a terminal error and will transition to `terminated` state.

      - `BetaManagedAgentsBillingErrorObject object`

        The caller's organization or workspace cannot make model requests — out of credits or spend limit reached. Retrying with the same credentials will not succeed; the caller must resolve the billing state.

        - `type: "billing_error"`

        - `message: string`

          Human-readable error description.

        - `retry_status: BetaManagedAgentsRetryStatusRetrying or BetaManagedAgentsRetryStatusExhausted or BetaManagedAgentsRetryStatusTerminal`

          What the client should do next.

          - `BetaManagedAgentsRetryStatusRetrying object`

            The server is retrying automatically. Client should wait; the same error type may fire again as retrying, then once as exhausted when the retry budget runs out.

          - `BetaManagedAgentsRetryStatusExhausted object`

            This turn is dead and the session returns to idle. Client may send a new prompt. User messages that the agent has not yet read stay queued for a later turn. If the session has `async_tools` enabled, it can stay `running` with no time limit. The client can send a new prompt before it goes idle, which can end open tool calls. It can also go idle with `requires_action` if a tool call still waits on the client.

          - `BetaManagedAgentsRetryStatusTerminal object`

            The session encountered a terminal error and will transition to `terminated` state.

      - `BetaManagedAgentsCredentialHostUnreachableErrorObject object`

        An `environment_variable` credential's `auth.networking.allowed_hosts` includes a host the environment's network policy does not permit.

        - `type: "credential_host_unreachable_error"`

        - `credential_id: string`

          ID of the affected credential.

        - `message: string`

          Human-readable error description.

        - `retry_status: BetaManagedAgentsRetryStatusRetrying or BetaManagedAgentsRetryStatusExhausted or BetaManagedAgentsRetryStatusTerminal`

          What the client should do next.

          - `BetaManagedAgentsRetryStatusRetrying object`

            The server is retrying automatically. Client should wait; the same error type may fire again as retrying, then once as exhausted when the retry budget runs out.

          - `BetaManagedAgentsRetryStatusExhausted object`

            This turn is dead and the session returns to idle. Client may send a new prompt. User messages that the agent has not yet read stay queued for a later turn. If the session has `async_tools` enabled, it can stay `running` with no time limit. The client can send a new prompt before it goes idle, which can end open tool calls. It can also go idle with `requires_action` if a tool call still waits on the client.

          - `BetaManagedAgentsRetryStatusTerminal object`

            The session encountered a terminal error and will transition to `terminated` state.

        - `vault_id: string`

          ID of the vault containing the affected credential.

      - `BetaManagedAgentsToolUseLimitReachedErrorObject object`

        The turn stopped at one of two limits on tool use, not because a request failed. One limit is on tool-use rounds (one model response that calls tools, plus running those tools, is one round). The other is on model responses in a row that each request a single tool call and are cut off by the model's output or context limit before the call is complete. None of those calls runs. `message` states the limit that applied. The thread goes idle with `stop_reason: retries_exhausted` (a child thread then terminates); the next `user.message` starts a new turn. If the session has `async_tools` enabled, the thread can stay `running` first. It can also go idle with `requires_action`, without terminating, if a tool call still waits on the client.

        - `type: "tool_use_limit_reached_error"`

        - `message: string`

          Human-readable error description.

        - `retry_status: BetaManagedAgentsRetryStatusRetrying or BetaManagedAgentsRetryStatusExhausted or BetaManagedAgentsRetryStatusTerminal`

          What the client should do next.

          - `BetaManagedAgentsRetryStatusRetrying object`

            The server is retrying automatically. Client should wait; the same error type may fire again as retrying, then once as exhausted when the retry budget runs out.

          - `BetaManagedAgentsRetryStatusExhausted object`

            This turn is dead and the session returns to idle. Client may send a new prompt. User messages that the agent has not yet read stay queued for a later turn. If the session has `async_tools` enabled, it can stay `running` with no time limit. The client can send a new prompt before it goes idle, which can end open tool calls. It can also go idle with `requires_action` if a tool call still waits on the client.

          - `BetaManagedAgentsRetryStatusTerminal object`

            The session encountered a terminal error and will transition to `terminated` state.

      - `BetaManagedAgentsCompactionLimitReachedErrorObject object`

        The turn stopped because the context was compacted the maximum number of times in a row without the model producing a message or a tool call, not because a request failed. The thread goes idle with `stop_reason: retries_exhausted` (a child thread then terminates); the next `user.message` starts a new turn. If the session has `async_tools` enabled, the thread can stay `running` first. It can also go idle with `requires_action`, without terminating, if a tool call still waits on the client.

        - `type: "compaction_limit_reached_error"`

        - `message: string`

          Human-readable error description.

        - `retry_status: BetaManagedAgentsRetryStatusRetrying or BetaManagedAgentsRetryStatusExhausted or BetaManagedAgentsRetryStatusTerminal`

          What the client should do next.

          - `BetaManagedAgentsRetryStatusRetrying object`

            The server is retrying automatically. Client should wait; the same error type may fire again as retrying, then once as exhausted when the retry budget runs out.

          - `BetaManagedAgentsRetryStatusExhausted object`

            This turn is dead and the session returns to idle. Client may send a new prompt. User messages that the agent has not yet read stay queued for a later turn. If the session has `async_tools` enabled, it can stay `running` with no time limit. The client can send a new prompt before it goes idle, which can end open tool calls. It can also go idle with `requires_action` if a tool call still waits on the client.

          - `BetaManagedAgentsRetryStatusTerminal object`

            The session encountered a terminal error and will transition to `terminated` state.

      - `BetaManagedAgentsRepositoryAuthenticationErrorObject object`

        The repository host rejected the credentials, or required credentials and received none.

        - `type: "repository_authentication_error"`

        - `message: string`

          Human-readable error description.

        - `repository_url: string or null`

          URL of the repository that could not be cloned. Null when it could not be identified.

        - `retry_status: BetaManagedAgentsRetryStatusRetrying or BetaManagedAgentsRetryStatusExhausted or BetaManagedAgentsRetryStatusTerminal`

          What the client should do next. Always `retrying`: the session keeps running without the repository.

          - `BetaManagedAgentsRetryStatusRetrying object`

            The server is retrying automatically. Client should wait; the same error type may fire again as retrying, then once as exhausted when the retry budget runs out.

          - `BetaManagedAgentsRetryStatusExhausted object`

            This turn is dead and the session returns to idle. Client may send a new prompt. User messages that the agent has not yet read stay queued for a later turn. If the session has `async_tools` enabled, it can stay `running` with no time limit. The client can send a new prompt before it goes idle, which can end open tool calls. It can also go idle with `requires_action` if a tool call still waits on the client.

          - `BetaManagedAgentsRetryStatusTerminal object`

            The session encountered a terminal error and will transition to `terminated` state.

      - `BetaManagedAgentsRepositoryForbiddenErrorObject object`

        The repository host refused access to the repository.

        - `type: "repository_forbidden_error"`

        - `message: string`

          Human-readable error description.

        - `repository_url: string or null`

          URL of the repository that could not be cloned. Null when it could not be identified.

        - `retry_status: BetaManagedAgentsRetryStatusRetrying or BetaManagedAgentsRetryStatusExhausted or BetaManagedAgentsRetryStatusTerminal`

          What the client should do next. Always `retrying`: the session keeps running without the repository.

          - `BetaManagedAgentsRetryStatusRetrying object`

            The server is retrying automatically. Client should wait; the same error type may fire again as retrying, then once as exhausted when the retry budget runs out.

          - `BetaManagedAgentsRetryStatusExhausted object`

            This turn is dead and the session returns to idle. Client may send a new prompt. User messages that the agent has not yet read stay queued for a later turn. If the session has `async_tools` enabled, it can stay `running` with no time limit. The client can send a new prompt before it goes idle, which can end open tool calls. It can also go idle with `requires_action` if a tool call still waits on the client.

          - `BetaManagedAgentsRetryStatusTerminal object`

            The session encountered a terminal error and will transition to `terminated` state.

      - `BetaManagedAgentsRepositoryNotFoundErrorObject object`

        The repository host reported the repository as not found.

        - `type: "repository_not_found_error"`

        - `message: string`

          Human-readable error description.

        - `repository_url: string or null`

          URL of the repository that could not be cloned. Null when it could not be identified.

        - `retry_status: BetaManagedAgentsRetryStatusRetrying or BetaManagedAgentsRetryStatusExhausted or BetaManagedAgentsRetryStatusTerminal`

          What the client should do next. Always `retrying`: the session keeps running without the repository.

          - `BetaManagedAgentsRetryStatusRetrying object`

            The server is retrying automatically. Client should wait; the same error type may fire again as retrying, then once as exhausted when the retry budget runs out.

          - `BetaManagedAgentsRetryStatusExhausted object`

            This turn is dead and the session returns to idle. Client may send a new prompt. User messages that the agent has not yet read stay queued for a later turn. If the session has `async_tools` enabled, it can stay `running` with no time limit. The client can send a new prompt before it goes idle, which can end open tool calls. It can also go idle with `requires_action` if a tool call still waits on the client.

          - `BetaManagedAgentsRetryStatusTerminal object`

            The session encountered a terminal error and will transition to `terminated` state.

      - `BetaManagedAgentsRepositoryCheckoutErrorObject object`

        The requested branch or commit does not exist in the repository.

        - `type: "repository_checkout_error"`

        - `message: string`

          Human-readable error description.

        - `repository_url: string or null`

          URL of the repository that could not be cloned. Null when it could not be identified.

        - `retry_status: BetaManagedAgentsRetryStatusRetrying or BetaManagedAgentsRetryStatusExhausted or BetaManagedAgentsRetryStatusTerminal`

          What the client should do next. Always `retrying`: the session keeps running without the repository.

          - `BetaManagedAgentsRetryStatusRetrying object`

            The server is retrying automatically. Client should wait; the same error type may fire again as retrying, then once as exhausted when the retry budget runs out.

          - `BetaManagedAgentsRetryStatusExhausted object`

            This turn is dead and the session returns to idle. Client may send a new prompt. User messages that the agent has not yet read stay queued for a later turn. If the session has `async_tools` enabled, it can stay `running` with no time limit. The client can send a new prompt before it goes idle, which can end open tool calls. It can also go idle with `requires_action` if a tool call still waits on the client.

          - `BetaManagedAgentsRetryStatusTerminal object`

            The session encountered a terminal error and will transition to `terminated` state.

      - `BetaManagedAgentsRepositoryCloneErrorObject object`

        The repository could not be cloned.

        - `type: "repository_clone_error"`

        - `message: string`

          Human-readable error description.

        - `repository_url: string or null`

          URL of the repository that could not be cloned. Null when it could not be identified.

        - `retry_status: BetaManagedAgentsRetryStatusRetrying or BetaManagedAgentsRetryStatusExhausted or BetaManagedAgentsRetryStatusTerminal`

          What the client should do next. Always `retrying`: the session keeps running without the repository.

          - `BetaManagedAgentsRetryStatusRetrying object`

            The server is retrying automatically. Client should wait; the same error type may fire again as retrying, then once as exhausted when the retry budget runs out.

          - `BetaManagedAgentsRetryStatusExhausted object`

            This turn is dead and the session returns to idle. Client may send a new prompt. User messages that the agent has not yet read stay queued for a later turn. If the session has `async_tools` enabled, it can stay `running` with no time limit. The client can send a new prompt before it goes idle, which can end open tool calls. It can also go idle with `requires_action` if a tool call still waits on the client.

          - `BetaManagedAgentsRetryStatusTerminal object`

            The session encountered a terminal error and will transition to `terminated` state.

      - `BetaManagedAgentsMediaDownloadFailedErrorObject object`

        The agent went on without an image or document, because its URL could not be downloaded.

        - `type: "media_download_failed_error"`

        - `content_index: number or null`

          The block's zero-based position in that event's `content`. Null when the position is not known.

          format: int32

        - `event_id: string or null`

          The `id` of the event whose `content` holds the block. Null when the event is not known.

        - `message: string`

          Human-readable error description.

        - `retry_status: BetaManagedAgentsRetryStatusRetrying or BetaManagedAgentsRetryStatusExhausted or BetaManagedAgentsRetryStatusTerminal`

          What the client should do next. Always `retrying`: the session keeps running without the content block.

          - `BetaManagedAgentsRetryStatusRetrying object`

            The server is retrying automatically. Client should wait; the same error type may fire again as retrying, then once as exhausted when the retry budget runs out.

          - `BetaManagedAgentsRetryStatusExhausted object`

            This turn is dead and the session returns to idle. Client may send a new prompt. User messages that the agent has not yet read stay queued for a later turn. If the session has `async_tools` enabled, it can stay `running` with no time limit. The client can send a new prompt before it goes idle, which can end open tool calls. It can also go idle with `requires_action` if a tool call still waits on the client.

          - `BetaManagedAgentsRetryStatusTerminal object`

            The session encountered a terminal error and will transition to `terminated` state.

      - `BetaManagedAgentsMediaProcessingFailedErrorObject object`

        The agent went on without an image or document, because its content could not be read.

        - `type: "media_processing_failed_error"`

        - `content_index: number or null`

          The block's zero-based position in that event's `content`. Null when the position is not known.

          format: int32

        - `event_id: string or null`

          The `id` of the event whose `content` holds the block. Null when the event is not known.

        - `message: string`

          Human-readable error description.

        - `retry_status: BetaManagedAgentsRetryStatusRetrying or BetaManagedAgentsRetryStatusExhausted or BetaManagedAgentsRetryStatusTerminal`

          What the client should do next. Always `retrying`: the session keeps running without the content block.

          - `BetaManagedAgentsRetryStatusRetrying object`

            The server is retrying automatically. Client should wait; the same error type may fire again as retrying, then once as exhausted when the retry budget runs out.

          - `BetaManagedAgentsRetryStatusExhausted object`

            This turn is dead and the session returns to idle. Client may send a new prompt. User messages that the agent has not yet read stay queued for a later turn. If the session has `async_tools` enabled, it can stay `running` with no time limit. The client can send a new prompt before it goes idle, which can end open tool calls. It can also go idle with `requires_action` if a tool call still waits on the client.

          - `BetaManagedAgentsRetryStatusTerminal object`

            The session encountered a terminal error and will transition to `terminated` state.

      - `BetaManagedAgentsImageDimensionsTooLargeErrorObject object`

        The agent went on without an image, because its width or height is over the limit. The limit is lower on a model request with many images.

        - `type: "image_dimensions_too_large_error"`

        - `content_index: number or null`

          The block's zero-based position in that event's `content`. Null when the position is not known.

          format: int32

        - `event_id: string or null`

          The `id` of the event whose `content` holds the block. Null when the event is not known.

        - `message: string`

          Human-readable error description.

        - `retry_status: BetaManagedAgentsRetryStatusRetrying or BetaManagedAgentsRetryStatusExhausted or BetaManagedAgentsRetryStatusTerminal`

          What the client should do next. Always `retrying`: the session keeps running without the content block.

          - `BetaManagedAgentsRetryStatusRetrying object`

            The server is retrying automatically. Client should wait; the same error type may fire again as retrying, then once as exhausted when the retry budget runs out.

          - `BetaManagedAgentsRetryStatusExhausted object`

            This turn is dead and the session returns to idle. Client may send a new prompt. User messages that the agent has not yet read stay queued for a later turn. If the session has `async_tools` enabled, it can stay `running` with no time limit. The client can send a new prompt before it goes idle, which can end open tool calls. It can also go idle with `requires_action` if a tool call still waits on the client.

          - `BetaManagedAgentsRetryStatusTerminal object`

            The session encountered a terminal error and will transition to `terminated` state.

      - `BetaManagedAgentsFileNotFoundErrorObject object`

        The agent went on without an image or document, because its File no longer exists or the session cannot access it.

        - `type: "file_not_found_error"`

        - `content_index: number or null`

          The block's zero-based position in that event's `content`. Null when the position is not known.

          format: int32

        - `event_id: string or null`

          The `id` of the event whose `content` holds the block. Null when the event is not known.

        - `message: string`

          Human-readable error description.

        - `retry_status: BetaManagedAgentsRetryStatusRetrying or BetaManagedAgentsRetryStatusExhausted or BetaManagedAgentsRetryStatusTerminal`

          What the client should do next. Always `retrying`: the session keeps running without the content block.

          - `BetaManagedAgentsRetryStatusRetrying object`

            The server is retrying automatically. Client should wait; the same error type may fire again as retrying, then once as exhausted when the retry budget runs out.

          - `BetaManagedAgentsRetryStatusExhausted object`

            This turn is dead and the session returns to idle. Client may send a new prompt. User messages that the agent has not yet read stay queued for a later turn. If the session has `async_tools` enabled, it can stay `running` with no time limit. The client can send a new prompt before it goes idle, which can end open tool calls. It can also go idle with `requires_action` if a tool call still waits on the client.

          - `BetaManagedAgentsRetryStatusTerminal object`

            The session encountered a terminal error and will transition to `terminated` state.

      - `BetaManagedAgentsMediaRejectedErrorObject object`

        The agent went on without an image or document, because a model request was rejected for a cause that has no type of its own. The image or document may be fine.

        - `type: "media_rejected_error"`

        - `content_index: number or null`

          The block's zero-based position in that event's `content`. Null when the position is not known.

          format: int32

        - `event_id: string or null`

          The `id` of the event whose `content` holds the block. Null when the event is not known.

        - `message: string`

          Human-readable error description.

        - `retry_status: BetaManagedAgentsRetryStatusRetrying or BetaManagedAgentsRetryStatusExhausted or BetaManagedAgentsRetryStatusTerminal`

          What the client should do next. Always `retrying`: the session keeps running without the content block.

          - `BetaManagedAgentsRetryStatusRetrying object`

            The server is retrying automatically. Client should wait; the same error type may fire again as retrying, then once as exhausted when the retry budget runs out.

          - `BetaManagedAgentsRetryStatusExhausted object`

            This turn is dead and the session returns to idle. Client may send a new prompt. User messages that the agent has not yet read stay queued for a later turn. If the session has `async_tools` enabled, it can stay `running` with no time limit. The client can send a new prompt before it goes idle, which can end open tool calls. It can also go idle with `requires_action` if a tool call still waits on the client.

          - `BetaManagedAgentsRetryStatusTerminal object`

            The session encountered a terminal error and will transition to `terminated` state.

    - `processed_at: string`

      Timestamp when the error occurred.

      format: date-time

  - `BetaManagedAgentsSessionStatusRescheduledEvent object`

    Indicates the session is recovering from an error state and is rescheduled for execution.

    - `type: "session.status_rescheduled"`

    - `id: string`

      Unique identifier for this event.

    - `processed_at: string`

      Timestamp of status change.

      format: date-time

  - `BetaManagedAgentsSessionStatusRunningEvent object`

    Indicates the session is actively running and the agent is working.

    - `type: "session.status_running"`

    - `id: string`

      Unique identifier for this event.

    - `processed_at: string`

      Timestamp of status change.

      format: date-time

  - `BetaManagedAgentsSessionStatusIdleEvent object`

    Indicates the agent has paused and is awaiting user input.

    - `type: "session.status_idle"`

    - `id: string`

      Unique identifier for this event.

    - `processed_at: string`

      Timestamp of status change.

      format: date-time

    - `stop_details: BetaManagedAgentsSessionRefusalStopDetails or null`

      Structured information about why the session stopped. `null` when there is nothing more to report.

      - `type: "refusal"`

      - `category: "cyber" or "bio" or "frontier_llm" or 3 more or null`

        The policy category that triggered the refusal, or `null` when there is no named category. New values can be added over time.

        - `"cyber"`

        - `"bio"`

        - `"frontier_llm"`

        - `"reasoning_extraction"`

        - `"general_harms"`

        - `"cryptanalysis"`

      - `explanation: string or null`

        Human-readable explanation of the refusal, or `null` when none is available. The wording can change, so do not parse it.

    - `stop_reason: BetaManagedAgentsSessionEndTurn or BetaManagedAgentsSessionRequiresAction or BetaManagedAgentsSessionRetriesExhausted or 2 more`

      - `BetaManagedAgentsSessionEndTurn object`

        The agent completed its turn naturally and is ready for the next user message.

        - `type: "end_turn"`

      - `BetaManagedAgentsSessionRequiresAction object`

        The agent is idle waiting on one or more blocking user-input events (tool confirmation, custom tool result, etc.). Resolving all of them transitions the session back to running. If the session has `async_tools` enabled, it can also go back to running after some of them are resolved, after an accepted `user.message`, or with no input from the client.

        - `type: "requires_action"`

        - `event_ids: array of string`

          The ids of events the agent is blocked on. Resolving fewer than all re-emits `session.status_idle` with the remainder. If the session has `async_tools` enabled, it can go to `running` first, and the next idle event can list other ids. Several idle events can list the same id, so execute each call only once.

      - `BetaManagedAgentsSessionRetriesExhausted object`

        The turn ended because repeated errors exhausted the retry budget or an error escalated to `retry_status: 'exhausted'`.

        - `type: "retries_exhausted"`

      - `BetaManagedAgentsSessionBudgetReached object`

        The agent stopped because the session's tracked list cost reached its budget, or because its usage includes a model with no list price (which the budget cannot measure). Raise the budget to continue — or, if raising is rejected because a model has no list price, remove the budget.

        - `type: "budget_reached"`

      - `BetaManagedAgentsSessionRefusal object`

        The turn ended because the model's response was refused, for example by a safety classifier.

        - `type: "refusal"`

  - `BetaManagedAgentsSessionStatusTerminatedEvent object`

    Indicates the session has terminated, either due to an error or completion.

    - `type: "session.status_terminated"`

    - `id: string`

      Unique identifier for this event.

    - `processed_at: string`

      Timestamp of status change.

      format: date-time

  - `BetaManagedAgentsSessionThreadCreatedEvent object`

    Emitted when a child thread is created. Written to the parent thread's output stream so clients observing the session see child creation.

    - `type: "session.thread_created"`

    - `id: string`

      Unique identifier for this event.

    - `agent_name: string`

      Name of the callable agent the thread runs.

    - `processed_at: string`

      Timestamp when the thread was created.

      format: date-time

    - `session_thread_id: string`

      Public `sthr_` ID of the newly created thread.

    - `workflow_run_id: string or null`

      Identifier of the workflow run that created the thread, or `null` for any other thread.

  - `BetaManagedAgentsSpanOutcomeEvaluationStartEvent object`

    Emitted when an outcome evaluation cycle begins.

    - `type: "span.outcome_evaluation_start"`

    - `id: string`

      Unique identifier for this event.

    - `iteration: number`

      0-indexed revision cycle. 0 is the first evaluation; 1 is the re-evaluation after the first revision; etc.

      format: int32

    - `outcome_id: string`

      The `outc_` ID of the outcome being evaluated.

    - `processed_at: string`

      Timestamp when outcome evaluation started.

      format: date-time

  - `BetaManagedAgentsSpanOutcomeEvaluationEndEvent object`

    Emitted when an outcome evaluation cycle completes. Carries the verdict and aggregate token usage. A verdict of `needs_revision` means another evaluation cycle follows; `satisfied`, `max_iterations_reached`, `failed`, or `interrupted` are terminal — no further evaluation cycles follow.

    - `type: "span.outcome_evaluation_end"`

    - `id: string`

      Unique identifier for this event.

    - `explanation: string`

      Human-readable explanation of the verdict. For `needs_revision`, describes which criteria failed and why.

    - `iteration: number`

      0-indexed revision cycle, matching the corresponding `span.outcome_evaluation_start`.

      format: int32

    - `outcome_evaluation_start_id: string`

      The id of the corresponding `span.outcome_evaluation_start` event.

    - `outcome_id: string`

      The `outc_` ID of the outcome being evaluated.

    - `processed_at: string`

      Timestamp when outcome evaluation ended.

      format: date-time

    - `result: string`

      Evaluation verdict. 'satisfied': criteria met, session goes idle. 'needs_revision': criteria not met, another revision cycle follows. 'max_iterations_reached': evaluation budget exhausted with criteria still unmet — one final acknowledgment turn follows before the session goes idle, but no further evaluation runs. 'failed': grader determined the rubric does not apply to the deliverables. 'interrupted': user sent an interrupt while evaluation was in progress.

    - `usage: BetaManagedAgentsSpanModelUsage`

      Aggregate token usage for this evaluation cycle. Sums across all grader model requests within the cycle.

      - `cache_creation_input_tokens: number`

        Tokens used to create prompt cache in this request.

        format: int32

      - `cache_read_input_tokens: number`

        Tokens read from prompt cache in this request.

        format: int32

      - `input_tokens: number`

        Input tokens consumed by this request.

        format: int32

      - `output_tokens: number`

        Output tokens generated by this request.

        format: int32

      - `speed: optional "standard" or "fast" or null`

        Inference speed tier this request actually ran at. Mirrors `usage.speed` on /v1/messages. Only present when the fast-mode beta is active.

        - `"standard"`

        - `"fast"`

  - `BetaManagedAgentsSpanModelRequestStartEvent object`

    Emitted when a model request is initiated by the agent.

    - `type: "span.model_request_start"`

    - `id: string`

      Unique identifier for this event.

    - `processed_at: string`

      Timestamp when the model request started.

      format: date-time

  - `BetaManagedAgentsSpanModelRequestEndEvent object`

    Emitted when a model request completes.

    - `type: "span.model_request_end"`

    - `id: string`

      Unique identifier for this event.

    - `is_error: boolean or null`

      Whether the model request resulted in an error.

    - `model_request_start_id: string`

      The id of the corresponding `span.model_request_start` event.

    - `model_usage: BetaManagedAgentsSpanModelUsage`

      Token usage for this model request.

    - `processed_at: string`

      Timestamp when the model request completed.

      format: date-time

  - `BetaManagedAgentsSpanOutcomeEvaluationOngoingEvent object`

    Periodic heartbeat emitted while an outcome evaluation cycle is in progress. Distinguishes 'evaluation is actively running' from 'evaluation is stuck' between the corresponding `span.outcome_evaluation_start` and `span.outcome_evaluation_end` events.

    - `type: "span.outcome_evaluation_ongoing"`

    - `id: string`

      Unique identifier for this event.

    - `iteration: number`

      0-indexed revision cycle, matching the corresponding `span.outcome_evaluation_start`.

      format: int32

    - `outcome_id: string`

      The `outc_` ID of the outcome being evaluated.

    - `processed_at: string`

      Timestamp when this heartbeat was emitted.

      format: date-time

  - `BetaManagedAgentsUserDefineOutcomeEvent object`

    Echo of a `user.define_outcome` input event. Carries the server-generated `outcome_id` that subsequent `span.outcome_evaluation_*` events reference.

    - `type: "user.define_outcome"`

    - `id: string`

      Unique identifier for this event.

    - `description: string`

      What the agent should produce. Copied from the input event.

    - `max_iterations: number or null`

      Evaluate-then-revise cycles before giving up. Default 3, max 20.

      format: int32

    - `outcome_id: string`

      Server-generated `outc_` ID for this outcome. Referenced by `span.outcome_evaluation_*` events and the session's `outcome_evaluations` list.

    - `processed_at: string`

      Timestamp when the outcome was accepted.

      format: date-time

    - `rubric: BetaManagedAgentsFileRubric or BetaManagedAgentsTextRubric`

      How to grade the outcome. File rubrics are currently resolved to their text content; clients should handle both variants.

      - `BetaManagedAgentsFileRubric object`

        Rubric referenced by a file uploaded via the Files API.

        - `type: "file"`

        - `file_id: string`

          ID of the rubric file.

      - `BetaManagedAgentsTextRubric object`

        Rubric content provided inline as text.

        - `type: "text"`

        - `content: string`

          Rubric content. Plain text or markdown — the grader treats it as freeform text.

  - `BetaManagedAgentsSessionDeletedEvent object`

    Emitted when a session has been deleted. Terminates any active event stream — no further events will be emitted for this session.

    - `type: "session.deleted"`

    - `id: string`

      Unique identifier for this event.

    - `processed_at: string`

      Timestamp when the session was deleted.

      format: date-time

  - `BetaManagedAgentsSessionThreadStatusRunningEvent object`

    A session thread has begun executing. Emitted on the thread's own stream and cross-posted to the primary stream for child threads.

    - `type: "session.thread_status_running"`

    - `id: string`

      Unique identifier for this event.

    - `agent_name: string`

      Name of the agent the thread runs.

    - `processed_at: string`

      Timestamp of the status transition.

      format: date-time

    - `session_thread_id: string`

      Public sthr_ ID of the thread that started running.

  - `BetaManagedAgentsSessionThreadStatusIdleEvent object`

    A session thread has yielded and is awaiting input. Emitted on the thread's own stream and cross-posted to the primary stream for child threads.

    - `type: "session.thread_status_idle"`

    - `id: string`

      Unique identifier for this event.

    - `agent_name: string`

      Name of the agent the thread runs.

    - `processed_at: string`

      Timestamp of the status transition.

      format: date-time

    - `session_thread_id: string`

      Public sthr_ ID of the thread that went idle.

    - `stop_details: BetaManagedAgentsSessionRefusalStopDetails or null`

      Structured information about why the thread stopped. `null` when there is nothing more to report.

    - `stop_reason: BetaManagedAgentsSessionEndTurn or BetaManagedAgentsSessionRequiresAction or BetaManagedAgentsSessionRetriesExhausted or 2 more`

      - `BetaManagedAgentsSessionEndTurn object`

        The agent completed its turn naturally and is ready for the next user message.

      - `BetaManagedAgentsSessionRequiresAction object`

        The agent is idle waiting on one or more blocking user-input events (tool confirmation, custom tool result, etc.). Resolving all of them transitions the session back to running. If the session has `async_tools` enabled, it can also go back to running after some of them are resolved, after an accepted `user.message`, or with no input from the client.

      - `BetaManagedAgentsSessionRetriesExhausted object`

        The turn ended because repeated errors exhausted the retry budget or an error escalated to `retry_status: 'exhausted'`.

      - `BetaManagedAgentsSessionBudgetReached object`

        The agent stopped because the session's tracked list cost reached its budget, or because its usage includes a model with no list price (which the budget cannot measure). Raise the budget to continue — or, if raising is rejected because a model has no list price, remove the budget.

      - `BetaManagedAgentsSessionRefusal object`

        The turn ended because the model's response was refused, for example by a safety classifier.

  - `BetaManagedAgentsSessionThreadStatusTerminatedEvent object`

    A session thread has terminated and will accept no further input. Emitted on the thread's own stream and cross-posted to the primary stream for child threads.

    - `type: "session.thread_status_terminated"`

    - `id: string`

      Unique identifier for this event.

    - `agent_name: string`

      Name of the agent the thread runs.

    - `processed_at: string`

      Timestamp of the status transition.

      format: date-time

    - `session_thread_id: string`

      Public sthr_ ID of the thread that terminated.

  - `BetaManagedAgentsUserToolResultEvent object`

    Event sent by the client providing the result of an agent-toolset tool execution. Only valid on `self_hosted` environments, where sandbox-routed tools are executed by the client rather than the server.

    - `type: "user.tool_result"`

    - `id: string`

      Unique identifier for this event.

    - `tool_use_id: string`

      The id of the `agent.tool_use` event this result corresponds to, which can be found in the last `session.status_idle` [event's](https://platform.claude.com/docs/en/api/beta/sessions/events/list?sdk=http#beta_managed_agents_session_requires_action.event_ids) `stop_reason.event_ids` field. If the session has `async_tools` enabled, the session may never enter the idle state, so watch for `agent.tool_use` events and not session status. Run a call only if its `evaluated_permission` is `allow`, or after a `user.tool_confirmation` allows it.

    - `content: optional array of BetaManagedAgentsTextBlock or BetaManagedAgentsImageBlock or BetaManagedAgentsDocumentBlock or BetaManagedAgentsSearchResultBlock`

      The result content returned by the tool.

      - `BetaManagedAgentsTextBlock object`

        Regular text content.

      - `BetaManagedAgentsImageBlock object`

        Image content specified directly as base64 data or as a reference via a URL.

      - `BetaManagedAgentsDocumentBlock object`

        Document content, either specified directly as base64 data, as text, or as a reference via a URL.

      - `BetaManagedAgentsSearchResultBlock object`

        A block containing a web search result.

    - `is_error: optional boolean or null`

      Whether the tool execution resulted in an error.

    - `processed_at: optional string or null`

      Timestamp when this result was processed.

      format: date-time

    - `session_thread_id: optional string or null`

      Set by the server to the subagent thread this result was routed to. Omitted when it was routed to the primary thread.

  - `BetaManagedAgentsSessionThreadStatusRescheduledEvent object`

    A session thread hit a transient error and is retrying automatically. Emitted on the thread's own stream and cross-posted to the primary stream for child threads.

    - `type: "session.thread_status_rescheduled"`

    - `id: string`

      Unique identifier for this event.

    - `agent_name: string`

      Name of the agent the thread runs.

    - `processed_at: string`

      Timestamp of the status transition.

      format: date-time

    - `session_thread_id: string`

      Public sthr_ ID of the thread that is retrying.

  - `BetaManagedAgentsSessionUpdatedEvent object`

    Emitted when an UpdateSession request changed at least one field. Carries only the fields that changed; absent fields were not part of the update. The new configuration applies from the next turn.

    - `type: "session.updated"`

    - `id: string`

      Unique identifier for this event.

    - `processed_at: string`

      Timestamp when the update was applied.

      format: date-time

    - `agent: optional BetaManagedAgentsSessionAgent or null`

      The session's effective agent configuration after the update. Present only when the update changed `agent` (tools or mcp_servers); when present it is the full materialised snapshot, not a diff.

      - `type: "agent"`

      - `id: string`

      - `description: string or null`

      - `execution_identity: BetaManagedAgentsExecutionIdentity`

        Execution principal snapshotted from the agent at session creation. Always present; `{"type": "service_account"}` when runs carry no customer-named principal.

        - `BetaManagedAgentsAWSRoleExecutionIdentity object`

          An AWS IAM role principal as returned in API responses.

          - `type: "aws_role"`

          - `role_arn: string`

            The IAM role's ARN.

        - `BetaManagedAgentsServiceAccountExecutionIdentity object`

          The Anthropic-managed service account as returned in API responses.

          - `type: "service_account"`

      - `mcp_servers: array of BetaManagedAgentsMCPServerURLDefinition`

        - `type: "url"`

        - `name: string`

        - `url: string`

      - `model: BetaManagedAgentsModelConfig`

        Model identifier and configuration.

        - `id: BetaManagedAgentsModel`

          The model that will power your agent.

          See [models](https://docs.anthropic.com/en/docs/models-overview) for additional details and options.

          - `"claude-opus-5-6"`

            Powerful intelligence for coding, knowledge work, and long-running agents

          - `"claude-sonnet-5-6"`

            Efficient model for coding and agents

          - `"claude-fable-5-2"`

            Built for the most ambitious work in coding, enterprise workflows, and the sciences

          - `"claude-haiku-5-5"`

            Fastest model for high-volume, real-time tasks

          - `"claude-sonnet-5-5"`

            Efficient model for coding and agents

          - `"claude-opus-5-5"`

            Powerful intelligence for coding, knowledge work, and long-running agents

          - `"claude-fable-5-1"`

            Frontier intelligence for ambitious tasks across coding, scientific discovery, and enterprise workflows

          - `"claude-sonnet-5"`

            Efficient model for coding and agents

          - `"claude-fable-5"`

            Next generation of intelligence for the hardest knowledge work and coding problems

          - `"claude-opus-5"`

            Powerful intelligence for long-running agents and coding

          - `"claude-opus-4-8"`

            Powerful intelligence for long-running agents and coding

          - `"claude-opus-4-7"`

            Powerful intelligence for long-running agents and coding

          - `"claude-opus-4-6"`

            Powerful intelligence for long-running agents and coding

          - `"claude-sonnet-4-6"`

            Best combination of speed and intelligence

          - `"claude-haiku-4-5"`

          - `"claude-haiku-4-5-20251001"`

          - `"claude-opus-4-5"`

            **Deprecated**: Will reach end-of-life on January 22, 2027. Please migrate to claude-opus-5-5. Visit https://docs.anthropic.com/en/docs/resources/model-deprecations for more information.

            Powerful intelligence for long-running agents and coding

          - `"claude-opus-4-5-20251101"`

            **Deprecated**: Will reach end-of-life on January 22, 2027. Please migrate to claude-opus-5-5. Visit https://docs.anthropic.com/en/docs/resources/model-deprecations for more information.

            Powerful intelligence for long-running agents and coding

          - `string`

        - `effort: optional BetaManagedAgentsEffortLow or BetaManagedAgentsEffortMedium or BetaManagedAgentsEffortHigh or 2 more`

          How hard Claude works on each inference call. One of `low`, `medium`, `high`, `xhigh`, `max`. Always present; resolved to the per-model default at save time when not supplied.

          - `BetaManagedAgentsEffortLow object`

            Low effort. Favors latency over reasoning depth.

            - `type: "low"`

          - `BetaManagedAgentsEffortMedium object`

            Medium effort. Balances latency and reasoning depth.

            - `type: "medium"`

          - `BetaManagedAgentsEffortHigh object`

            High effort. Favors reasoning depth.

            - `type: "high"`

          - `BetaManagedAgentsEffortXHigh object`

            Extra-high effort. Not all models accept this level.

            - `type: "xhigh"`

          - `BetaManagedAgentsEffortMax object`

            Maximum effort. Favors reasoning depth over latency.

            - `type: "max"`

        - `inference_geo: optional string`

          Geographic region for model inference. When unset, requests fall through to the workspace's default_inference_geo.

        - `speed: optional "standard" or "fast"`

          Inference speed mode. `fast` provides significantly faster output token generation at premium pricing. Defaults to `standard`. Not all models support `fast`; invalid combinations are rejected at create time.

          - `"standard"`

          - `"fast"`

      - `multiagent: BetaManagedAgentsSessionMultiagent or null`

        Resolved multiagent orchestration configuration. Null when the agent is single-threaded.

        - `BetaManagedAgentsSessionMultiagentCoordinator object`

          Resolved coordinator topology with full agent definitions for each roster member.

          - `type: "coordinator"`

          - `agents: array of BetaManagedAgentsSessionThreadAgent or BetaManagedAgentsAdvisor`

            Full `agent` definitions the coordinator may spawn as session threads.

            - `BetaManagedAgentsSessionThreadAgent object`

              Resolved `agent` definition for a single `session_thread`. Snapshot of the agent at thread creation time. The multiagent roster is not repeated here; read it from `Session.agent`.

              - `type: "agent"`

              - `id: string`

              - `description: string or null`

              - `execution_identity: BetaManagedAgentsExecutionIdentity`

                Execution principal snapshotted from the agent at session creation. Always present; `{"type": "service_account"}` when runs carry no customer-named principal.

              - `mcp_servers: array of BetaManagedAgentsMCPServerURLDefinition`

                - `type: "url"`

                - `name: string`

                - `url: string`

              - `model: BetaManagedAgentsModelConfig`

                Model identifier and configuration.

              - `name: string`

              - `skills: array of BetaManagedAgentsAnthropicSkill or BetaManagedAgentsCustomSkill`

                - `BetaManagedAgentsAnthropicSkill object`

                  A resolved Anthropic-managed skill.

                  - `type: "anthropic"`

                  - `skill_id: string`

                  - `version: string`

                - `BetaManagedAgentsCustomSkill object`

                  A resolved user-created custom skill.

                  - `type: "custom"`

                  - `skill_id: string`

                  - `version: string`

              - `system: string or null`

              - `tools: array of BetaManagedAgentsAgentToolset20260401 or BetaManagedAgentsMCPToolset or BetaManagedAgentsCustomTool`

                - `BetaManagedAgentsAgentToolset20260401 object`

                  - `type: "agent_toolset_20260401"`

                  - `configs: array of BetaManagedAgentsAgentToolConfig`

                    - `BetaManagedAgentsBashToolConfig object`

                      Configuration for the bash tool.

                      - `type: "bash"`

                      - `enabled: boolean`

                      - `name: "bash"`

                      - `permission_policy: BetaManagedAgentsAlwaysAllowPolicy or BetaManagedAgentsAlwaysAskPolicy or BetaManagedAgentsAutoPolicy`

                        Permission policy for tool execution.

                        - `BetaManagedAgentsAlwaysAllowPolicy object`

                          Tool calls are automatically approved without user confirmation.

                          - `type: "always_allow"`

                        - `BetaManagedAgentsAlwaysAskPolicy object`

                          Tool calls require user confirmation before execution.

                          - `type: "always_ask"`

                        - `BetaManagedAgentsAutoPolicy object`

                          The server decides each tool call individually: it judges, from the tool, its input, and the session content so far, whether the call is safe to execute or high-risk, and evaluates it to allow when judged safe and to deny when judged high-risk. A call the server cannot reach a judgement on evaluates to ask, or for some causes to deny, for example when the organization is out of credits or has reached a spend limit.

                          - `type: "auto"`

                    - `BetaManagedAgentsEditToolConfig object`

                      Configuration for the edit tool.

                      - `type: "edit"`

                      - `enabled: boolean`

                      - `name: "edit"`

                      - `permission_policy: BetaManagedAgentsAlwaysAllowPolicy or BetaManagedAgentsAlwaysAskPolicy or BetaManagedAgentsAutoPolicy`

                        Permission policy for tool execution.

                        - `BetaManagedAgentsAlwaysAllowPolicy object`

                          Tool calls are automatically approved without user confirmation.

                        - `BetaManagedAgentsAlwaysAskPolicy object`

                          Tool calls require user confirmation before execution.

                        - `BetaManagedAgentsAutoPolicy object`

                          The server decides each tool call individually: it judges, from the tool, its input, and the session content so far, whether the call is safe to execute or high-risk, and evaluates it to allow when judged safe and to deny when judged high-risk. A call the server cannot reach a judgement on evaluates to ask, or for some causes to deny, for example when the organization is out of credits or has reached a spend limit.

                    - `BetaManagedAgentsReadToolConfig object`

                      Configuration for the read tool.

                      - `type: "read"`

                      - `enabled: boolean`

                      - `name: "read"`

                      - `permission_policy: BetaManagedAgentsAlwaysAllowPolicy or BetaManagedAgentsAlwaysAskPolicy or BetaManagedAgentsAutoPolicy`

                        Permission policy for tool execution.

                        - `BetaManagedAgentsAlwaysAllowPolicy object`

                          Tool calls are automatically approved without user confirmation.

                        - `BetaManagedAgentsAlwaysAskPolicy object`

                          Tool calls require user confirmation before execution.

                        - `BetaManagedAgentsAutoPolicy object`

                          The server decides each tool call individually: it judges, from the tool, its input, and the session content so far, whether the call is safe to execute or high-risk, and evaluates it to allow when judged safe and to deny when judged high-risk. A call the server cannot reach a judgement on evaluates to ask, or for some causes to deny, for example when the organization is out of credits or has reached a spend limit.

                    - `BetaManagedAgentsWriteToolConfig object`

                      Configuration for the write tool.

                      - `type: "write"`

                      - `enabled: boolean`

                      - `name: "write"`

                      - `permission_policy: BetaManagedAgentsAlwaysAllowPolicy or BetaManagedAgentsAlwaysAskPolicy or BetaManagedAgentsAutoPolicy`

                        Permission policy for tool execution.

                        - `BetaManagedAgentsAlwaysAllowPolicy object`

                          Tool calls are automatically approved without user confirmation.

                        - `BetaManagedAgentsAlwaysAskPolicy object`

                          Tool calls require user confirmation before execution.

                        - `BetaManagedAgentsAutoPolicy object`

                          The server decides each tool call individually: it judges, from the tool, its input, and the session content so far, whether the call is safe to execute or high-risk, and evaluates it to allow when judged safe and to deny when judged high-risk. A call the server cannot reach a judgement on evaluates to ask, or for some causes to deny, for example when the organization is out of credits or has reached a spend limit.

                    - `BetaManagedAgentsGlobToolConfig object`

                      Configuration for the glob tool.

                      - `type: "glob"`

                      - `enabled: boolean`

                      - `name: "glob"`

                      - `permission_policy: BetaManagedAgentsAlwaysAllowPolicy or BetaManagedAgentsAlwaysAskPolicy or BetaManagedAgentsAutoPolicy`

                        Permission policy for tool execution.

                        - `BetaManagedAgentsAlwaysAllowPolicy object`

                          Tool calls are automatically approved without user confirmation.

                        - `BetaManagedAgentsAlwaysAskPolicy object`

                          Tool calls require user confirmation before execution.

                        - `BetaManagedAgentsAutoPolicy object`

                          The server decides each tool call individually: it judges, from the tool, its input, and the session content so far, whether the call is safe to execute or high-risk, and evaluates it to allow when judged safe and to deny when judged high-risk. A call the server cannot reach a judgement on evaluates to ask, or for some causes to deny, for example when the organization is out of credits or has reached a spend limit.

                    - `BetaManagedAgentsGrepToolConfig object`

                      Configuration for the grep tool.

                      - `type: "grep"`

                      - `enabled: boolean`

                      - `name: "grep"`

                      - `permission_policy: BetaManagedAgentsAlwaysAllowPolicy or BetaManagedAgentsAlwaysAskPolicy or BetaManagedAgentsAutoPolicy`

                        Permission policy for tool execution.

                        - `BetaManagedAgentsAlwaysAllowPolicy object`

                          Tool calls are automatically approved without user confirmation.

                        - `BetaManagedAgentsAlwaysAskPolicy object`

                          Tool calls require user confirmation before execution.

                        - `BetaManagedAgentsAutoPolicy object`

                          The server decides each tool call individually: it judges, from the tool, its input, and the session content so far, whether the call is safe to execute or high-risk, and evaluates it to allow when judged safe and to deny when judged high-risk. A call the server cannot reach a judgement on evaluates to ask, or for some causes to deny, for example when the organization is out of credits or has reached a spend limit.

                    - `BetaManagedAgentsWebFetchToolConfig object`

                      Configuration for the web_fetch tool.

                      - `type: "web_fetch"`

                      - `enabled: boolean`

                      - `name: "web_fetch"`

                      - `permission_policy: BetaManagedAgentsAlwaysAllowPolicy or BetaManagedAgentsAlwaysAskPolicy or BetaManagedAgentsAutoPolicy`

                        Permission policy for tool execution.

                        - `BetaManagedAgentsAlwaysAllowPolicy object`

                          Tool calls are automatically approved without user confirmation.

                        - `BetaManagedAgentsAlwaysAskPolicy object`

                          Tool calls require user confirmation before execution.

                        - `BetaManagedAgentsAutoPolicy object`

                          The server decides each tool call individually: it judges, from the tool, its input, and the session content so far, whether the call is safe to execute or high-risk, and evaluates it to allow when judged safe and to deny when judged high-risk. A call the server cannot reach a judgement on evaluates to ask, or for some causes to deny, for example when the organization is out of credits or has reached a spend limit.

                      - `url_sources: BetaManagedAgentsWebFetchURLSources or null`

                        Which sources contribute URLs the tool may fetch, always in the object form. Null when not set, which allows every source.

                        - `client_tool_results: BetaManagedAgentsWebFetchURLSourceToolFilter or null`

                          Which custom tools' results contribute URLs that may be fetched. Null when not set, which allows every custom tool's results.

                          - `BetaManagedAgentsWebFetchURLSourceAll object`

                            Every URL from this source may be fetched. This is the default.

                            - `type: "all"`

                          - `BetaManagedAgentsWebFetchURLSourceNone object`

                            This source contributes no URLs that may be fetched.

                            - `type: "none"`

                          - `BetaManagedAgentsWebFetchURLSourceOnly object`

                            Only the named tools' results contribute URLs that may be fetched.

                            - `type: "only"`

                            - `tools: array of BetaManagedAgentsWebFetchURLSourceToolReference`

                              The tools whose results contribute. Between 1 and 128 entries, each with a different name. An empty list is rejected; use "none" to allow no tool's results.

                              - `type: "tool_reference"`

                                Must be "tool_reference".

                              - `name: string`

                                Name of the tool. Compared exactly, so upper and lower case letters are different.

                                minLength: 1, maxLength: 128

                          - `BetaManagedAgentsWebFetchURLSourceExcept object`

                            Every tool's results contribute URLs that may be fetched, except the named tools' results.

                            - `type: "except"`

                            - `tools: array of BetaManagedAgentsWebFetchURLSourceToolReference`

                              The tools whose results do not contribute. Between 1 and 128 entries, each with a different name. An empty list is rejected; use "all" to leave out no tool's results.

                              - `type: "tool_reference"`

                                Must be "tool_reference".

                              - `name: string`

                                Name of the tool. Compared exactly, so upper and lower case letters are different.

                                minLength: 1, maxLength: 128

                        - `server_tool_results: BetaManagedAgentsWebFetchURLSourceToolFilter or null`

                          Which of the web_search and web_fetch tools' results contribute URLs that may be fetched. Null when not set, which allows both.

                        - `user_input: BetaManagedAgentsWebFetchURLSourceUserInput or null`

                          Whether URLs in the text of user messages may be fetched. Null when not set, which allows them.

                          - `BetaManagedAgentsWebFetchURLSourceAll object`

                            Every URL from this source may be fetched. This is the default.

                          - `BetaManagedAgentsWebFetchURLSourceNone object`

                            This source contributes no URLs that may be fetched.

                      - `allowed_domains: optional array of string`

                      - `blocked_domains: optional array of string`

                      - `max_content_tokens: optional number or null`

                        format: int32

                    - `BetaManagedAgentsWebSearchToolConfig object`

                      Configuration for the web_search tool.

                      - `type: "web_search"`

                      - `enabled: boolean`

                      - `name: "web_search"`

                      - `permission_policy: BetaManagedAgentsAlwaysAllowPolicy or BetaManagedAgentsAlwaysAskPolicy or BetaManagedAgentsAutoPolicy`

                        Permission policy for tool execution.

                        - `BetaManagedAgentsAlwaysAllowPolicy object`

                          Tool calls are automatically approved without user confirmation.

                        - `BetaManagedAgentsAlwaysAskPolicy object`

                          Tool calls require user confirmation before execution.

                        - `BetaManagedAgentsAutoPolicy object`

                          The server decides each tool call individually: it judges, from the tool, its input, and the session content so far, whether the call is safe to execute or high-risk, and evaluates it to allow when judged safe and to deny when judged high-risk. A call the server cannot reach a judgement on evaluates to ask, or for some causes to deny, for example when the organization is out of credits or has reached a spend limit.

                      - `allowed_domains: optional array of string`

                      - `blocked_domains: optional array of string`

                      - `user_location: optional BetaManagedAgentsUserLocation or null`

                        Approximate user location for search result localization.

                        - `type: "approximate"`

                          Location precision. Only "approximate" is supported.

                        - `city: optional string or null`

                          City name.

                          minLength: 1, maxLength: 255

                        - `country: optional string or null`

                          Two-letter ISO 3166-1 country code, uppercase.

                          pattern: ^[A-Z]{2}$

                        - `region: optional string or null`

                          Region or state name.

                          minLength: 1, maxLength: 255

                        - `timezone: optional string or null`

                          IANA timezone identifier, e.g. "America/Los_Angeles".

                          minLength: 1, maxLength: 255

                  - `default_config: BetaManagedAgentsAgentToolsetDefaultConfig`

                    Resolved default configuration for agent tools.

                    - `enabled: boolean`

                    - `permission_policy: BetaManagedAgentsAlwaysAllowPolicy or BetaManagedAgentsAlwaysAskPolicy or BetaManagedAgentsAutoPolicy`

                      Permission policy for tool execution.

                      - `BetaManagedAgentsAlwaysAllowPolicy object`

                        Tool calls are automatically approved without user confirmation.

                      - `BetaManagedAgentsAlwaysAskPolicy object`

                        Tool calls require user confirmation before execution.

                      - `BetaManagedAgentsAutoPolicy object`

                        The server decides each tool call individually: it judges, from the tool, its input, and the session content so far, whether the call is safe to execute or high-risk, and evaluates it to allow when judged safe and to deny when judged high-risk. A call the server cannot reach a judgement on evaluates to ask, or for some causes to deny, for example when the organization is out of credits or has reached a spend limit.

                - `BetaManagedAgentsMCPToolset object`

                  - `type: "mcp_toolset"`

                  - `configs: array of BetaManagedAgentsMCPToolConfig`

                    - `enabled: boolean`

                    - `name: string`

                    - `permission_policy: BetaManagedAgentsAlwaysAllowPolicy or BetaManagedAgentsAlwaysAskPolicy or BetaManagedAgentsAutoPolicy`

                      Permission policy for tool execution.

                      - `BetaManagedAgentsAlwaysAllowPolicy object`

                        Tool calls are automatically approved without user confirmation.

                      - `BetaManagedAgentsAlwaysAskPolicy object`

                        Tool calls require user confirmation before execution.

                      - `BetaManagedAgentsAutoPolicy object`

                        The server decides each tool call individually: it judges, from the tool, its input, and the session content so far, whether the call is safe to execute or high-risk, and evaluates it to allow when judged safe and to deny when judged high-risk. A call the server cannot reach a judgement on evaluates to ask, or for some causes to deny, for example when the organization is out of credits or has reached a spend limit.

                  - `default_config: BetaManagedAgentsMCPToolsetDefaultConfig`

                    Resolved default configuration for all tools from an MCP server.

                    - `enabled: boolean`

                    - `permission_policy: BetaManagedAgentsAlwaysAllowPolicy or BetaManagedAgentsAlwaysAskPolicy or BetaManagedAgentsAutoPolicy`

                      Permission policy for tool execution.

                      - `BetaManagedAgentsAlwaysAllowPolicy object`

                        Tool calls are automatically approved without user confirmation.

                      - `BetaManagedAgentsAlwaysAskPolicy object`

                        Tool calls require user confirmation before execution.

                      - `BetaManagedAgentsAutoPolicy object`

                        The server decides each tool call individually: it judges, from the tool, its input, and the session content so far, whether the call is safe to execute or high-risk, and evaluates it to allow when judged safe and to deny when judged high-risk. A call the server cannot reach a judgement on evaluates to ask, or for some causes to deny, for example when the organization is out of credits or has reached a spend limit.

                  - `mcp_server_name: string`

                - `BetaManagedAgentsCustomTool object`

                  A custom tool as returned in API responses.

                  - `type: "custom"`

                  - `description: string`

                  - `input_schema: BetaManagedAgentsCustomToolInputSchema`

                    JSON Schema for custom tool input parameters.

                    - `type: "object"`

                    - `properties: optional map[unknown] or null`

                    - `required: optional array of string or null`

                  - `name: string`

                  - `permission_policy: optional BetaManagedAgentsAlwaysAllowPolicy or BetaManagedAgentsAlwaysAskPolicy or BetaManagedAgentsAutoPolicy`

                    Permission policy for this tool. Can be absent when none was set, which means always_allow.

                    - `BetaManagedAgentsAlwaysAllowPolicy object`

                      Tool calls are automatically approved without user confirmation.

                    - `BetaManagedAgentsAlwaysAskPolicy object`

                      Tool calls require user confirmation before execution.

                    - `BetaManagedAgentsAutoPolicy object`

                      The server decides each tool call individually: it judges, from the tool, its input, and the session content so far, whether the call is safe to execute or high-risk, and evaluates it to allow when judged safe and to deny when judged high-risk. A call the server cannot reach a judgement on evaluates to ask, or for some causes to deny, for example when the organization is out of credits or has reached a spend limit.

              - `version: number`

                format: int32

            - `BetaManagedAgentsAdvisor object`

              Platform advisor roster entry: a model the session's primary thread may consult mid-turn.

              - `type: "advisor"`

              - `model: string`

                The advisor model id.

        - `BetaManagedAgentsSessionMultiagent20261001 object`

          Resolved multiagent configuration with three members, as copied to the `session` at creation.

          - `type: "multiagent_20261001"`

          - `advisor: BetaManagedAgentsMultiagentAdvisor`

            Whether the session's primary thread can consult an advisor model.

            - `BetaManagedAgentsMultiagentAdvisorEnabled object`

              The session's primary thread can consult `model` mid-turn.

              - `type: "enabled"`

              - `model: string`

                The advisor model id.

            - `BetaManagedAgentsMultiagentAdvisorDisabled object`

              The agent has no advisor.

              - `type: "disabled"`

          - `subagents: BetaManagedAgentsSessionMultiagentSubagents`

            Whether the agent can spawn session threads.

            - `BetaManagedAgentsSessionMultiagentSubagentsEnabled object`

              The agent can spawn session threads.

              - `type: "enabled"`

              - `inline_agents: BetaManagedAgentsMultiagentInlineAgents`

                Whether the agent can define inline agents, which are not saved, when it spawns session threads.

                - `BetaManagedAgentsMultiagentInlineAgentsEnabled object`

                  The agent can define inline agents.

                  - `type: "enabled"`

                - `BetaManagedAgentsMultiagentInlineAgentsDisabled object`

                  The agent cannot define inline agents.

                  - `type: "disabled"`

              - `predefined_agents: array of BetaManagedAgentsSessionThreadAgent`

                Full `agent` definitions of the predefined agents, which are saved agents that this agent can spawn as session threads.

                - `type: "agent"`

                - `id: string`

                - `description: string or null`

                - `execution_identity: BetaManagedAgentsExecutionIdentity`

                  Execution principal snapshotted from the agent at session creation. Always present; `{"type": "service_account"}` when runs carry no customer-named principal.

                - `mcp_servers: array of BetaManagedAgentsMCPServerURLDefinition`

                - `model: BetaManagedAgentsModelConfig`

                  Model identifier and configuration.

                - `name: string`

                - `skills: array of BetaManagedAgentsAnthropicSkill or BetaManagedAgentsCustomSkill`

                - `system: string or null`

                - `tools: array of BetaManagedAgentsAgentToolset20260401 or BetaManagedAgentsMCPToolset or BetaManagedAgentsCustomTool`

                - `version: number`

                  format: int32

            - `BetaManagedAgentsMultiagentSubagentsDisabled object`

              The agent cannot spawn session threads.

              - `type: "disabled"`

          - `workflows: BetaManagedAgentsSessionMultiagentWorkflows`

            Whether the agent can start workflow runs.

            - `BetaManagedAgentsSessionMultiagentWorkflowsEnabled object`

              The agent can start workflow runs.

              - `type: "enabled"`

              - `inline_agents: BetaManagedAgentsMultiagentInlineAgents`

                Whether a run's plan can define inline agents, which are not saved.

              - `predefined_agents: array of BetaManagedAgentsSessionThreadAgent`

                Full `agent` definitions of the predefined agents, which are saved agents that a run's plan can use.

                - `type: "agent"`

                - `id: string`

                - `description: string or null`

                - `execution_identity: BetaManagedAgentsExecutionIdentity`

                  Execution principal snapshotted from the agent at session creation. Always present; `{"type": "service_account"}` when runs carry no customer-named principal.

                - `mcp_servers: array of BetaManagedAgentsMCPServerURLDefinition`

                - `model: BetaManagedAgentsModelConfig`

                  Model identifier and configuration.

                - `name: string`

                - `skills: array of BetaManagedAgentsAnthropicSkill or BetaManagedAgentsCustomSkill`

                - `system: string or null`

                - `tools: array of BetaManagedAgentsAgentToolset20260401 or BetaManagedAgentsMCPToolset or BetaManagedAgentsCustomTool`

                - `version: number`

                  format: int32

            - `BetaManagedAgentsMultiagentWorkflowsDisabled object`

              The agent cannot start workflow runs.

              - `type: "disabled"`

      - `name: string`

      - `skills: array of BetaManagedAgentsAnthropicSkill or BetaManagedAgentsCustomSkill`

        - `BetaManagedAgentsAnthropicSkill object`

          A resolved Anthropic-managed skill.

        - `BetaManagedAgentsCustomSkill object`

          A resolved user-created custom skill.

      - `system: string or null`

      - `tools: array of BetaManagedAgentsAgentToolset20260401 or BetaManagedAgentsMCPToolset or BetaManagedAgentsCustomTool`

        - `BetaManagedAgentsAgentToolset20260401 object`

        - `BetaManagedAgentsMCPToolset object`

        - `BetaManagedAgentsCustomTool object`

          A custom tool as returned in API responses.

      - `version: number`

        format: int32

    - `budget: optional BetaManagedAgentsBudgetLimit or null`

      The session's budget after the update: the new budget when set or replaced, or null when the update removed it. Present only when the update changed the budget.

      - `type: "limit"`

      - `max_list_cost: BetaMonetaryAmount`

        Maximum list cost the session may accrue. List price is used regardless of any negotiated discount, so the cap fires at or before the actual charge.

        - `amount: string`

          Amount in minor units of the currency, as an integer decimal string with no leading zeros: "2500" is $25.00 and "50" is fifty cents. A string rather than a number so no float rounding is ever applied.

          maxLength: 19, pattern: ^(0|[1-9]\d*)$

        - `currency: BetaCurrency`

          Uppercase ISO-4217 currency code. `USD` is the only currency currently supported; the accepted set is closed and grows only when a new currency is priced.

    - `metadata: optional map[string]`

      The session's full metadata bag after the update. Present when the update set non-empty metadata; absent when metadata was unchanged or cleared to empty.

    - `title: optional string or null`

      The session's new title. Present only when the update changed it.

  - `BetaManagedAgentsStartEvent object`

    Opens a preview of a buffered event. Carries the previewed event's type and id only. Followed by zero or more event_delta events with the same event id, normally concluded by the buffered event carrying that id. If the producing model request ends without that event (an error or interrupt mid-stream), its terminal span.model_request_end closes the preview. Only sent on stream connections that opt in via event_deltas; never appears in event history.

    - `type: "event_start"`

    - `event: BetaManagedAgentsStartEventPreview`

      The previewed event's type and id. The event type determines which delta types the preview's event_delta events carry: agent.message events stream content_delta fragments; agent.thinking previews are start-only — no deltas follow, and the buffered agent.thinking with the same id concludes them.

      - `BetaManagedAgentsAgentMessagePreview object`

        - `type: "agent.message"`

        - `id: string`

          The id the buffered agent.message will carry if it is emitted. Matches the event_id on this preview's event_delta events.

      - `BetaManagedAgentsAgentThinkingPreview object`

        - `type: "agent.thinking"`

        - `id: string`

          The id the buffered agent.thinking will carry if it is emitted. Start-only — no event_delta events follow.

  - `BetaManagedAgentsDeltaEvent object`

    An incremental update to an event that is still being streamed. Deltas are best-effort and may stop early; when the buffered event with id == event_id is produced it carries the complete content. A model request that ends early (an error or interrupt) produces no buffered event — its terminal span.model_request_end closes the preview. Only sent on stream connections that opt in via event_deltas; never appears in event history.

    - `type: "event_delta"`

    - `delta: BetaManagedAgentsDeltaContent`

      One fragment of the previewed event. The delta type is named for the previewed event's field it streams into: agent.message events stream content_delta fragments, each a partial element of the content array.

      - `type: "content_delta"`

      - `content: BetaManagedAgentsTextBlock`

        A partial element of the content array at index, typed like the element itself — the same shape the buffered agent.message carries in content.

      - `index: optional number`

        Which entry in the previewed event's content array this fragment lands in. Insert content as that entry when the index is new; append to the existing entry otherwise.

    - `event_id: string`

      The id of the event being previewed. Matches event.id on the corresponding event_start and the buffered event that reconciles the preview.

  - `BetaManagedAgentsSystemMessageEvent object`

    A mid-conversation system message event. Carries system-role content that is appended to the session as a `role: "system"` turn.

    - `type: "system.message"`

    - `id: string`

      Unique identifier for this event.

    - `content: array of BetaManagedAgentsSystemContentBlock`

      System content blocks. Text-only.

      - `type: "text"`

      - `text: string`

        The text content.

        minLength: 1

    - `processed_at: optional string or null`

      Timestamp when this system message was processed.

      format: date-time

  - `BetaManagedAgentsSessionUsageEvent object`

    Periodic snapshot of the session's cumulative usage and tracked list cost.

    - `type: "session.usage"`

    - `id: string`

      Unique identifier for this event.

    - `processed_at: string`

      Timestamp when the snapshot was taken.

      format: date-time

    - `usage: BetaManagedAgentsSessionUsageSnapshot`

      The session's cumulative usage at the snapshot time.

      - `active_seconds: optional number`

        Cumulative time in seconds during which the session had at least one thread in running status. Overlapping activity from concurrent threads is counted once. This is the duration the session's runtime cost is priced on.

        format: double

      - `cache_creation: optional BetaManagedAgentsCacheCreationUsage`

        Tokens used to create prompt cache entries, broken down by cache TTL.

        - `ephemeral_1h_input_tokens: optional number`

          Tokens used to create 1-hour ephemeral cache entries.

          format: int64

        - `ephemeral_5m_input_tokens: optional number`

          Tokens used to create 5-minute ephemeral cache entries.

          format: int64

      - `cache_read_input_tokens: optional number`

        Total tokens read from prompt cache.

        format: int64

      - `input_tokens: optional number`

        Total input tokens consumed across all turns.

        format: int64

      - `list_cost: optional BetaMonetaryAmount`

        Cumulative list cost of the session across all turns, priced at public list rates.

      - `output_tokens: optional number`

        Total output tokens generated across all turns.

        format: int64

      - `server_tool_use: optional BetaManagedAgentsServerToolUsage`

        Cumulative server-executed tool usage across all turns.

        - `web_fetch_requests: optional number`

          Number of server-executed web fetch requests.

          format: int32

        - `web_search_requests: optional number`

          Number of server-executed web search requests.

          format: int32

    - `budget: optional BetaManagedAgentsBudgetLimit or null`

      The session's configured budget at the snapshot time, or null when the session has no budget.

  - `BetaManagedAgentsWorkflowRunCreatedEvent object`

    A workflow run was created. A workflow run is background work that the session's agent starts. Emitted once per run, before the run's other `workflow_run.*` events.

    - `type: "workflow_run.created"`

    - `id: string`

      Unique identifier for this event.

    - `description: string or null`

      Description that the agent gave the run, passed on as written, or `null` if it gave none.

    - `name: string`

      Name that the agent gave the run, passed on as written, or a name that the server assigned.

    - `phases: array of BetaManagedAgentsWorkflowRunPhase`

      The phases that the run's plan declares, in the plan's order. Can be empty.

      - `id: string`

        Unique identifier for the phase.

      - `description: string or null`

        Description that the agent gave the phase, passed on as written, or `null` if it gave none.

      - `name: string`

        Name that the agent gave the phase, passed on as written.

    - `processed_at: string`

      Timestamp when this event was processed.

      format: date-time

    - `workflow_run_id: string`

      Identifier of the run. The same value is on all of the run's `workflow_run.*` events.

  - `BetaManagedAgentsWorkflowRunStatusEndedEvent object`

    A workflow run ended. Emitted once per run, as the last of the run's `workflow_run.*` events.

    - `type: "workflow_run.status_ended"`

    - `id: string`

      Unique identifier for this event.

    - `processed_at: string`

      Timestamp when this event was processed.

      format: date-time

    - `result: BetaManagedAgentsWorkflowRunResult`

      How the run ended.

      - `BetaManagedAgentsWorkflowRunResultCompleted object`

        The run's plan, a program that the agent wrote, finished. This does not say whether the work succeeded.

        - `type: "completed"`

      - `BetaManagedAgentsWorkflowRunResultErrorObject object`

        The run failed or reached its time limit.

        - `type: "error"`

        - `error: BetaManagedAgentsWorkflowRunErrorObject`

          Why the run did not finish.

          - `BetaManagedAgentsTimeoutWorkflowRunErrorObject object`

            The run reached its time limit.

            - `type: "timeout_error"`

            - `message: string`

              Short explanation written by the server. It never contains content from the run or its agents.

          - `BetaManagedAgentsProgramWorkflowRunErrorObject object`

            The plan, a program that the agent wrote, failed, or the server refused it.

            - `type: "program_error"`

            - `message: string`

              Short explanation written by the server. It never contains content from the run or its agents.

          - `BetaManagedAgentsUnknownWorkflowRunErrorObject object`

            A failure that has no type of its own.

            - `type: "unknown_error"`

            - `message: string`

              Short explanation written by the server. It never contains content from the run or its agents.

          - `BetaManagedAgentsThreadLimitWorkflowRunErrorObject object`

            The run exceeded the limit on the number of threads that a run can create.

            - `type: "thread_limit_error"`

            - `message: string`

              Short explanation written by the server. It never contains content from the run or its agents.

          - `BetaManagedAgentsMaxWorkflowRunsWorkflowRunErrorObject object`

            No run was created, because the session was at its limit of open workflow runs, which are runs that have not ended. Only `workflow_run.error` carries this type.

            - `type: "max_workflow_runs_error"`

            - `message: string`

              Short explanation written by the server. It never contains content from the run or its agents.

      - `BetaManagedAgentsWorkflowRunResultStopped object`

        The agent stopped the run.

        - `type: "stopped"`

    - `workflow_run_id: string`

      Identifier of the run. The same value is on all of the run's `workflow_run.*` events.

  - `BetaManagedAgentsWorkflowRunPhaseStartedEvent object`

    A workflow run's plan entered a phase.

    - `type: "workflow_run.phase_started"`

    - `id: string`

      Unique identifier for this event.

    - `processed_at: string`

      Timestamp when this event was processed.

      format: date-time

    - `workflow_run_id: string`

      Identifier of the run. The same value is on all of the run's `workflow_run.*` events.

    - `workflow_run_phase_id: string`

      Identifier of the phase, as in `phases` on the run's `workflow_run.created` event.

  - `BetaManagedAgentsWorkflowRunPhaseEndedEvent object`

    A workflow run's plan left a phase, or the run's end closed it. Emitted once for every `workflow_run.phase_started` event, before the run's `workflow_run.status_ended` event. The event does not say whether the plan finished the phase's work, or why it left.

    - `type: "workflow_run.phase_ended"`

    - `id: string`

      Unique identifier for this event.

    - `phase_started_id: string`

      Identifier of the `workflow_run.phase_started` event that opened the phase.

    - `processed_at: string`

      Timestamp when this event was processed.

      format: date-time

    - `workflow_run_id: string`

      Identifier of the run. The same value is on all of the run's `workflow_run.*` events.

    - `workflow_run_phase_id: string`

      Identifier of the phase, as in `phases` on the run's `workflow_run.created` event.

  - `BetaManagedAgentsWorkflowRunStatusRunningEvent object`

    A workflow run is running. Emitted when the run starts to execute, and each time it resumes after being idle. A run that starts idle emits `workflow_run.status_idle` first.

    - `type: "workflow_run.status_running"`

    - `id: string`

      Unique identifier for this event.

    - `processed_at: string`

      Timestamp when this event was processed.

      format: date-time

    - `workflow_run_id: string`

      Identifier of the run. The same value is on all of the run's `workflow_run.*` events.

  - `BetaManagedAgentsWorkflowRunStatusIdleEvent object`

    A workflow run is idle. Emitted each time the run goes idle, whatever the cause. If the run ends while idle, no `workflow_run.status_running` comes between this event and its `workflow_run.status_ended`.

    - `type: "workflow_run.status_idle"`

    - `id: string`

      Unique identifier for this event.

    - `processed_at: string`

      Timestamp when this event was processed.

      format: date-time

    - `workflow_run_id: string`

      Identifier of the run. The same value is on all of the run's `workflow_run.*` events.

  - `BetaManagedAgentsWorkflowRunErrorEvent object`

    A workflow run met an error, or an error kept a run from being created. A run that ends with a `result.type` of `error` emits this event before its `workflow_run.status_ended`, with the same `error`.

    - `type: "workflow_run.error"`

    - `id: string`

      Unique identifier for this event.

    - `error: BetaManagedAgentsWorkflowRunErrorObject`

      Why the run did not finish, or was not created.

    - `processed_at: string`

      Timestamp when this event was processed.

      format: date-time

    - `workflow_run_id: string or null`

      Identifier of the run that met the error, or `null` when the error kept a run from being created.

### Example

```bash
curl https://api.anthropic.com/v1/sessions/$SESSION_ID/threads/$THREAD_ID/stream \
    -H 'anthropic-version: 2026-10-21' \
    -H 'anthropic-beta: managed-agents-2026-04-01' \
    -H "Authorization: Bearer $ANTHROPIC_API_KEY"
```

#### Response (200)

```json
{
  "id": "sevt_011CZkZGPp1iBcp4kaQSihUm",
  "content": [
    {
      "text": "Where is my order #1234?",
      "type": "text"
    }
  ],
  "type": "user.message",
  "processed_at": "2026-03-15T10:00:00Z"
}
```

### Example (Claude Platform on AWS)

```bash
curl https://aws-external-anthropic.$AWS_REGION.api.aws/v1/sessions/$SESSION_ID/threads/$THREAD_ID/stream \
    -H 'anthropic-version: 2026-10-21' \
    -H 'anthropic-beta: managed-agents-2026-04-01' \
    --aws-sigv4 "aws:amz:$AWS_REGION:aws-external-anthropic" \
    --user "$AWS_ACCESS_KEY_ID:$AWS_SECRET_ACCESS_KEY" \
    -H "x-amz-security-token: $AWS_SESSION_TOKEN" \
    -H "anthropic-workspace-id: $ANTHROPIC_AWS_WORKSPACE_ID"
```

### Example (Google Cloud, Anthropic managed)

```bash
curl https://claude.googleapis.com/v1/projects/$ANTHROPIC_GOOGLE_CLOUD_PROJECT/locations/global/workspaces/$ANTHROPIC_GOOGLE_CLOUD_WORKSPACE_ID/invoke/v1/sessions/$SESSION_ID/threads/$THREAD_ID/stream \
    -H 'anthropic-version: 2026-10-21' \
    -H 'anthropic-beta: managed-agents-2026-04-01' \
    -H "Authorization: Bearer $(gcloud auth application-default print-access-token)"
```