---
title: External Keys
url: https://platform.claude.com/docs/en/api/beta/organization/external_keys
---

# External Keys

## Create External Key

**POST** `/v1/organizations/external_keys`

Create an external key config owned by the caller's organization.

### Headers

- `"anthropic-version": optional string`

  The version of the Claude API you want to use.

  Read more about versioning and our version history [here](https://platform.claude.com/docs/en/api/versioning?sdk=http).

### Body parameters

- `provider_config: BetaAWSExternalKeyConfig or BetaGCPExternalKeyConfig or BetaAzureExternalKeyConfigParam`

  KMS provider identity and auth coordinates.

  - `BetaAWSExternalKeyConfig object`

    - `type: "aws"`

    - `kms_arn: string`

      Full ARN of the AWS KMS key. On Claude Platform on AWS, alias ARNs are rejected, and your organization's own key must be a single-Region key.

      maxLength: 2048

    - `region: optional string or null`

      AWS region. Derived from `kms_arn` if omitted.

    - `role_arn: optional string or null`

      **Deprecated**: Leave this field out.

      IAM role ARN. This field is ignored.

  - `BetaGCPExternalKeyConfig object`

    - `type: "gcp"`

    - `key_name: string`

      Full resource name of the Cloud KMS key.

  - `BetaAzureExternalKeyConfigParam object`

    Azure Key Vault provider configuration.

    - `type: "azure"`

    - `key_name: string`

      Name of the key within the vault.

    - `tenant_id: string`

      Azure AD tenant ID.

    - `vault_uri: string`

      Key Vault data-plane URI — `https://{vault-name}.vault.azure.net` or `https://{hsm-name}.managedhsm.azure.net`.

    - `client_id: optional string or null`

      Azure AD application (client) ID. Omit to use Anthropic's multitenant app. Provide only if using a single-tenant app registration in the customer's directory.

- `display_name: optional string or null`

  Human-friendly display name.

  minLength: 1, maxLength: 255

- `geo: optional "us"`

  Data residency geo. Only `us` is supported.

- `user_profile_id: optional string or null`

  ID of a user profile to bind the key to. A user profile represents one of your customers: bind a customer's key to that customer's user profile. A key bound to a user profile can only be attached to a Workspace that has the same user profile, and the binding cannot be changed later. Omit this field only for your organization's own key, never a customer's. A key created without a user profile ID can't be attached to a Workspace that has a user profile, and you can't add one to the key later.

### Returns

- `BetaExternalKey object`

  CMEK external key config belonging to the caller's organization.

  Configs are organization-scoped. Workspaces attach to a config; once any
  workspace references it, the provider fields become effectively immutable
  (existing encrypted data needs the config for decrypt).

  - `type: "external_key"`

    default: external_key

  - `id: string`

    Identifier of the external key config: a tagged ID prefixed `ekey_`, or, on Claude Platform on AWS, an AWS KMS key's ARN.

  - `attachment: BetaExternalKeyAttachedAttachment or BetaExternalKeyUnattachedAttachment`

    Whether any workspace uses this config to encrypt its data — counting live and archived workspaces (an archived workspace's data remains encrypted under the config), excluding deleted ones. Only an attached config is used by the encryption path; an `unattached` config is inert and can be deleted.

    - `BetaExternalKeyAttachedAttachment object`

      - `type: "attached"`

        default: attached

    - `BetaExternalKeyUnattachedAttachment object`

      - `type: "unattached"`

        default: unattached

  - `created_at: string`

    format: date-time

  - `display_name: string or null`

    Human-friendly display name. Null if none was set.

  - `geo: string`

    Data residency geo. Selects the region this key is used in.

  - `provider_config: BetaAWSExternalKeyConfig or BetaGCPExternalKeyConfig or BetaAzureExternalKeyConfig`

    KMS provider identity and auth coordinates.

    - `BetaAWSExternalKeyConfig object`

      - `type: "aws"`

      - `kms_arn: string`

        Full ARN of the AWS KMS key. On Claude Platform on AWS, alias ARNs are rejected, and your organization's own key must be a single-Region key.

        maxLength: 2048

      - `region: optional string or null`

        AWS region. Derived from `kms_arn` if omitted.

      - `role_arn: optional string or null`

        **Deprecated**: Leave this field out.

        IAM role ARN. This field is ignored.

    - `BetaGCPExternalKeyConfig object`

      - `type: "gcp"`

      - `key_name: string`

        Full resource name of the Cloud KMS key.

    - `BetaAzureExternalKeyConfig object`

      - `type: "azure"`

      - `key_name: string`

        Name of the key within the vault.

      - `tenant_id: string`

        Azure AD tenant ID.

      - `vault_uri: string`

        Key Vault data-plane URI — `https://{vault-name}.vault.azure.net` or `https://{hsm-name}.managedhsm.azure.net`.

      - `client_id: optional string or null`

        Azure AD application (client) ID. Omit to use Anthropic's multitenant app. Provide only if using a single-tenant app registration in the customer's directory.

  - `updated_at: string`

    format: date-time

  - `user_profile_id: string or null`

    ID of the user profile the key is bound to, or null if the key is not bound to one. A key bound to a user profile can only be attached to a Workspace that has the same user profile. A key that isn't bound can only be attached to a Workspace that has no user profile.

### Errors

Any method can also return the general [HTTP errors](https://platform.claude.com/docs/en/api/errors?sdk=http).

Each code below is the value of `error.details.error_code` in the response body.

- `user_profile_not_found` (HTTP status 400)

  The request depends on a user profile that does not exist in the organization or is no longer active. The request either names this user profile by ID, or names a resource, such as an External Key, that is bound to it.

- `sandbox_egress_restricted` (HTTP status 403)

  The request came from a Claude sandbox with restricted network access, which is not allowed to make this request. Send it from outside the sandbox, or from a sandbox with unrestricted network access.

### Example

```bash
curl https://api.anthropic.com/v1/organizations/external_keys \
    -H 'Content-Type: application/json' \
    -H 'anthropic-version: 2026-10-21' \
    -H "Authorization: Bearer $ANTHROPIC_API_KEY" \
    -d '{
          "provider_config": {
            "kms_arn": "arn:aws:kms:us-east-1:111122223333:key/abcd1234-5678-90ab-cdef-000011112222",
            "type": "aws"
          },
          "user_profile_id": "uprof_01SDCCSbTxrXDpWc1phhtcfK"
        }'
```

#### Response (200)

```json
{
  "id": "ekey_01SDCCSbTxrXDpWc1phhtcfK",
  "attachment": {
    "type": "attached"
  },
  "created_at": "2024-10-30T23:58:27.427722Z",
  "display_name": "prod-us-key",
  "geo": "us",
  "provider_config": {
    "kms_arn": "arn:aws:kms:us-east-1:111122223333:key/abcd1234-5678-90ab-cdef-000011112222",
    "type": "aws",
    "region": "us-east-1",
    "role_arn": "arn:aws:iam::111122223333:role/anthropic-cmek"
  },
  "type": "external_key",
  "updated_at": "2024-10-30T23:58:27.427722Z",
  "user_profile_id": "uprof_01SDCCSbTxrXDpWc1phhtcfK"
}
```

### Example (Claude Platform on AWS)

```bash
curl https://aws-external-anthropic.$AWS_REGION.api.aws/v1/organizations/external_keys \
    -H 'Content-Type: application/json' \
    -H 'anthropic-version: 2026-10-21' \
    --aws-sigv4 "aws:amz:$AWS_REGION:aws-external-anthropic" \
    --user "$AWS_ACCESS_KEY_ID:$AWS_SECRET_ACCESS_KEY" \
    -H "x-amz-security-token: $AWS_SESSION_TOKEN" \
    -H "anthropic-workspace-id: $ANTHROPIC_AWS_WORKSPACE_ID" \
    -d '{
          "provider_config": {
            "kms_arn": "arn:aws:kms:us-east-1:111122223333:key/abcd1234-5678-90ab-cdef-000011112222",
            "type": "aws"
          },
          "user_profile_id": "uprof_01SDCCSbTxrXDpWc1phhtcfK"
        }'
```

### Example (Google Cloud, Anthropic managed)

```bash
curl https://claude.googleapis.com/v1/projects/$ANTHROPIC_GOOGLE_CLOUD_PROJECT/locations/global/claudeOrganization/invoke/v1/organizations/external_keys \
    -H 'Content-Type: application/json' \
    -H 'anthropic-version: 2026-10-21' \
    -H "Authorization: Bearer $(gcloud auth application-default print-access-token)" \
    -d '{
          "provider_config": {
            "kms_arn": "arn:aws:kms:us-east-1:111122223333:key/abcd1234-5678-90ab-cdef-000011112222",
            "type": "aws"
          },
          "user_profile_id": "uprof_01SDCCSbTxrXDpWc1phhtcfK"
        }'
```

## List External Keys

**GET** `/v1/organizations/external_keys`

List external key configs in the caller's organization.

Results are ordered by creation time (newest first). Use the
`next_page` cursor from the response to fetch subsequent pages.

### Query parameters

- `limit: optional number`

  Number of results per page.

  default: 20, minimum: 1, maximum: 100

- `page: optional string`

  Opaque cursor from a previous response's `next_page`.

### Headers

- `"anthropic-version": optional string`

  The version of the Claude API you want to use.

  Read more about versioning and our version history [here](https://platform.claude.com/docs/en/api/versioning?sdk=http).

### Returns

- `data: array of BetaExternalKey`

  - `type: "external_key"`

    default: external_key

  - `id: string`

    Identifier of the external key config: a tagged ID prefixed `ekey_`, or, on Claude Platform on AWS, an AWS KMS key's ARN.

  - `attachment: BetaExternalKeyAttachedAttachment or BetaExternalKeyUnattachedAttachment`

    Whether any workspace uses this config to encrypt its data — counting live and archived workspaces (an archived workspace's data remains encrypted under the config), excluding deleted ones. Only an attached config is used by the encryption path; an `unattached` config is inert and can be deleted.

    - `BetaExternalKeyAttachedAttachment object`

      - `type: "attached"`

        default: attached

    - `BetaExternalKeyUnattachedAttachment object`

      - `type: "unattached"`

        default: unattached

  - `created_at: string`

    format: date-time

  - `display_name: string or null`

    Human-friendly display name. Null if none was set.

  - `geo: string`

    Data residency geo. Selects the region this key is used in.

  - `provider_config: BetaAWSExternalKeyConfig or BetaGCPExternalKeyConfig or BetaAzureExternalKeyConfig`

    KMS provider identity and auth coordinates.

    - `BetaAWSExternalKeyConfig object`

      - `type: "aws"`

      - `kms_arn: string`

        Full ARN of the AWS KMS key. On Claude Platform on AWS, alias ARNs are rejected, and your organization's own key must be a single-Region key.

        maxLength: 2048

      - `region: optional string or null`

        AWS region. Derived from `kms_arn` if omitted.

      - `role_arn: optional string or null`

        **Deprecated**: Leave this field out.

        IAM role ARN. This field is ignored.

    - `BetaGCPExternalKeyConfig object`

      - `type: "gcp"`

      - `key_name: string`

        Full resource name of the Cloud KMS key.

    - `BetaAzureExternalKeyConfig object`

      - `type: "azure"`

      - `key_name: string`

        Name of the key within the vault.

      - `tenant_id: string`

        Azure AD tenant ID.

      - `vault_uri: string`

        Key Vault data-plane URI — `https://{vault-name}.vault.azure.net` or `https://{hsm-name}.managedhsm.azure.net`.

      - `client_id: optional string or null`

        Azure AD application (client) ID. Omit to use Anthropic's multitenant app. Provide only if using a single-tenant app registration in the customer's directory.

  - `updated_at: string`

    format: date-time

  - `user_profile_id: string or null`

    ID of the user profile the key is bound to, or null if the key is not bound to one. A key bound to a user profile can only be attached to a Workspace that has the same user profile. A key that isn't bound can only be attached to a Workspace that has no user profile.

- `next_page: string or null`

  Opaque cursor for the next page, or null if no more results. Pass as `?page=` to fetch the next page.

### Example

```bash
curl https://api.anthropic.com/v1/organizations/external_keys \
    -H 'anthropic-version: 2026-10-21' \
    -H "Authorization: Bearer $ANTHROPIC_API_KEY"
```

#### Response (200)

```json
{
  "data": [
    {
      "id": "ekey_01SDCCSbTxrXDpWc1phhtcfK",
      "attachment": {
        "type": "attached"
      },
      "created_at": "2024-10-30T23:58:27.427722Z",
      "display_name": "prod-us-key",
      "geo": "us",
      "provider_config": {
        "kms_arn": "arn:aws:kms:us-east-1:111122223333:key/abcd1234-5678-90ab-cdef-000011112222",
        "type": "aws",
        "region": "us-east-1",
        "role_arn": "arn:aws:iam::111122223333:role/anthropic-cmek"
      },
      "type": "external_key",
      "updated_at": "2024-10-30T23:58:27.427722Z",
      "user_profile_id": "uprof_01SDCCSbTxrXDpWc1phhtcfK"
    }
  ],
  "next_page": "next_page"
}
```

### Example (Claude Platform on AWS)

```bash
curl https://aws-external-anthropic.$AWS_REGION.api.aws/v1/organizations/external_keys \
    -H 'anthropic-version: 2026-10-21' \
    --aws-sigv4 "aws:amz:$AWS_REGION:aws-external-anthropic" \
    --user "$AWS_ACCESS_KEY_ID:$AWS_SECRET_ACCESS_KEY" \
    -H "x-amz-security-token: $AWS_SESSION_TOKEN" \
    -H "anthropic-workspace-id: $ANTHROPIC_AWS_WORKSPACE_ID"
```

### Example (Google Cloud, Anthropic managed)

```bash
curl https://claude.googleapis.com/v1/projects/$ANTHROPIC_GOOGLE_CLOUD_PROJECT/locations/global/claudeOrganization/invoke/v1/organizations/external_keys \
    -H 'anthropic-version: 2026-10-21' \
    -H "Authorization: Bearer $(gcloud auth application-default print-access-token)"
```

## Get External Key

**GET** `/v1/organizations/external_keys/{external_key_id}`

Retrieve a single external key config in the caller's organization by ID.

### Path parameters

- `external_key_id: string`

  ID of the External Key.

  maxLength: 2048

### Headers

- `"anthropic-version": optional string`

  The version of the Claude API you want to use.

  Read more about versioning and our version history [here](https://platform.claude.com/docs/en/api/versioning?sdk=http).

### Returns

- `BetaExternalKey object`

  CMEK external key config belonging to the caller's organization.

  Configs are organization-scoped. Workspaces attach to a config; once any
  workspace references it, the provider fields become effectively immutable
  (existing encrypted data needs the config for decrypt).

  - `type: "external_key"`

    default: external_key

  - `id: string`

    Identifier of the external key config: a tagged ID prefixed `ekey_`, or, on Claude Platform on AWS, an AWS KMS key's ARN.

  - `attachment: BetaExternalKeyAttachedAttachment or BetaExternalKeyUnattachedAttachment`

    Whether any workspace uses this config to encrypt its data — counting live and archived workspaces (an archived workspace's data remains encrypted under the config), excluding deleted ones. Only an attached config is used by the encryption path; an `unattached` config is inert and can be deleted.

    - `BetaExternalKeyAttachedAttachment object`

      - `type: "attached"`

        default: attached

    - `BetaExternalKeyUnattachedAttachment object`

      - `type: "unattached"`

        default: unattached

  - `created_at: string`

    format: date-time

  - `display_name: string or null`

    Human-friendly display name. Null if none was set.

  - `geo: string`

    Data residency geo. Selects the region this key is used in.

  - `provider_config: BetaAWSExternalKeyConfig or BetaGCPExternalKeyConfig or BetaAzureExternalKeyConfig`

    KMS provider identity and auth coordinates.

    - `BetaAWSExternalKeyConfig object`

      - `type: "aws"`

      - `kms_arn: string`

        Full ARN of the AWS KMS key. On Claude Platform on AWS, alias ARNs are rejected, and your organization's own key must be a single-Region key.

        maxLength: 2048

      - `region: optional string or null`

        AWS region. Derived from `kms_arn` if omitted.

      - `role_arn: optional string or null`

        **Deprecated**: Leave this field out.

        IAM role ARN. This field is ignored.

    - `BetaGCPExternalKeyConfig object`

      - `type: "gcp"`

      - `key_name: string`

        Full resource name of the Cloud KMS key.

    - `BetaAzureExternalKeyConfig object`

      - `type: "azure"`

      - `key_name: string`

        Name of the key within the vault.

      - `tenant_id: string`

        Azure AD tenant ID.

      - `vault_uri: string`

        Key Vault data-plane URI — `https://{vault-name}.vault.azure.net` or `https://{hsm-name}.managedhsm.azure.net`.

      - `client_id: optional string or null`

        Azure AD application (client) ID. Omit to use Anthropic's multitenant app. Provide only if using a single-tenant app registration in the customer's directory.

  - `updated_at: string`

    format: date-time

  - `user_profile_id: string or null`

    ID of the user profile the key is bound to, or null if the key is not bound to one. A key bound to a user profile can only be attached to a Workspace that has the same user profile. A key that isn't bound can only be attached to a Workspace that has no user profile.

### Example

```bash
curl https://api.anthropic.com/v1/organizations/external_keys/$EXTERNAL_KEY_ID \
    -H 'anthropic-version: 2026-10-21' \
    -H "Authorization: Bearer $ANTHROPIC_API_KEY"
```

#### Response (200)

```json
{
  "id": "ekey_01SDCCSbTxrXDpWc1phhtcfK",
  "attachment": {
    "type": "attached"
  },
  "created_at": "2024-10-30T23:58:27.427722Z",
  "display_name": "prod-us-key",
  "geo": "us",
  "provider_config": {
    "kms_arn": "arn:aws:kms:us-east-1:111122223333:key/abcd1234-5678-90ab-cdef-000011112222",
    "type": "aws",
    "region": "us-east-1",
    "role_arn": "arn:aws:iam::111122223333:role/anthropic-cmek"
  },
  "type": "external_key",
  "updated_at": "2024-10-30T23:58:27.427722Z",
  "user_profile_id": "uprof_01SDCCSbTxrXDpWc1phhtcfK"
}
```

### Example (Claude Platform on AWS)

```bash
curl https://aws-external-anthropic.$AWS_REGION.api.aws/v1/organizations/external_keys/$EXTERNAL_KEY_ID \
    -H 'anthropic-version: 2026-10-21' \
    --aws-sigv4 "aws:amz:$AWS_REGION:aws-external-anthropic" \
    --user "$AWS_ACCESS_KEY_ID:$AWS_SECRET_ACCESS_KEY" \
    -H "x-amz-security-token: $AWS_SESSION_TOKEN" \
    -H "anthropic-workspace-id: $ANTHROPIC_AWS_WORKSPACE_ID"
```

### Example (Google Cloud, Anthropic managed)

```bash
curl https://claude.googleapis.com/v1/projects/$ANTHROPIC_GOOGLE_CLOUD_PROJECT/locations/global/claudeOrganization/invoke/v1/organizations/external_keys/$EXTERNAL_KEY_ID \
    -H 'anthropic-version: 2026-10-21' \
    -H "Authorization: Bearer $(gcloud auth application-default print-access-token)"
```

## Update External Key

**POST** `/v1/organizations/external_keys/{external_key_id}`

Partially update an external key config. Omitted fields are left unchanged.

`display_name` is always editable. `geo` and `provider_config` cannot
be changed once any workspace references this config, and a Google Cloud
key's provider and `key_name` cannot be changed at all.

### Path parameters

- `external_key_id: string`

  ID of the External Key.

  maxLength: 2048

### Headers

- `"anthropic-version": optional string`

  The version of the Claude API you want to use.

  Read more about versioning and our version history [here](https://platform.claude.com/docs/en/api/versioning?sdk=http).

### Body parameters

- `display_name: optional string or null`

  Human-friendly display name.

  minLength: 1, maxLength: 255

- `geo: optional "us" or null`

  Data residency geo. Only `us` is supported.

- `provider_config: optional BetaAWSExternalKeyConfig or BetaGCPExternalKeyConfig or BetaAzureExternalKeyConfigParam or null`

  KMS provider identity and auth coordinates.

  - `BetaAWSExternalKeyConfig object`

    - `type: "aws"`

    - `kms_arn: string`

      Full ARN of the AWS KMS key. On Claude Platform on AWS, alias ARNs are rejected, and your organization's own key must be a single-Region key.

      maxLength: 2048

    - `region: optional string or null`

      AWS region. Derived from `kms_arn` if omitted.

    - `role_arn: optional string or null`

      **Deprecated**: Leave this field out.

      IAM role ARN. This field is ignored.

  - `BetaGCPExternalKeyConfig object`

    - `type: "gcp"`

    - `key_name: string`

      Full resource name of the Cloud KMS key.

  - `BetaAzureExternalKeyConfigParam object`

    Azure Key Vault provider configuration.

    - `type: "azure"`

    - `key_name: string`

      Name of the key within the vault.

    - `tenant_id: string`

      Azure AD tenant ID.

    - `vault_uri: string`

      Key Vault data-plane URI — `https://{vault-name}.vault.azure.net` or `https://{hsm-name}.managedhsm.azure.net`.

    - `client_id: optional string or null`

      Azure AD application (client) ID. Omit to use Anthropic's multitenant app. Provide only if using a single-tenant app registration in the customer's directory.

### Returns

- `BetaExternalKey object`

  CMEK external key config belonging to the caller's organization.

  Configs are organization-scoped. Workspaces attach to a config; once any
  workspace references it, the provider fields become effectively immutable
  (existing encrypted data needs the config for decrypt).

  - `type: "external_key"`

    default: external_key

  - `id: string`

    Identifier of the external key config: a tagged ID prefixed `ekey_`, or, on Claude Platform on AWS, an AWS KMS key's ARN.

  - `attachment: BetaExternalKeyAttachedAttachment or BetaExternalKeyUnattachedAttachment`

    Whether any workspace uses this config to encrypt its data — counting live and archived workspaces (an archived workspace's data remains encrypted under the config), excluding deleted ones. Only an attached config is used by the encryption path; an `unattached` config is inert and can be deleted.

    - `BetaExternalKeyAttachedAttachment object`

      - `type: "attached"`

        default: attached

    - `BetaExternalKeyUnattachedAttachment object`

      - `type: "unattached"`

        default: unattached

  - `created_at: string`

    format: date-time

  - `display_name: string or null`

    Human-friendly display name. Null if none was set.

  - `geo: string`

    Data residency geo. Selects the region this key is used in.

  - `provider_config: BetaAWSExternalKeyConfig or BetaGCPExternalKeyConfig or BetaAzureExternalKeyConfig`

    KMS provider identity and auth coordinates.

    - `BetaAWSExternalKeyConfig object`

      - `type: "aws"`

      - `kms_arn: string`

        Full ARN of the AWS KMS key. On Claude Platform on AWS, alias ARNs are rejected, and your organization's own key must be a single-Region key.

        maxLength: 2048

      - `region: optional string or null`

        AWS region. Derived from `kms_arn` if omitted.

      - `role_arn: optional string or null`

        **Deprecated**: Leave this field out.

        IAM role ARN. This field is ignored.

    - `BetaGCPExternalKeyConfig object`

      - `type: "gcp"`

      - `key_name: string`

        Full resource name of the Cloud KMS key.

    - `BetaAzureExternalKeyConfig object`

      - `type: "azure"`

      - `key_name: string`

        Name of the key within the vault.

      - `tenant_id: string`

        Azure AD tenant ID.

      - `vault_uri: string`

        Key Vault data-plane URI — `https://{vault-name}.vault.azure.net` or `https://{hsm-name}.managedhsm.azure.net`.

      - `client_id: optional string or null`

        Azure AD application (client) ID. Omit to use Anthropic's multitenant app. Provide only if using a single-tenant app registration in the customer's directory.

  - `updated_at: string`

    format: date-time

  - `user_profile_id: string or null`

    ID of the user profile the key is bound to, or null if the key is not bound to one. A key bound to a user profile can only be attached to a Workspace that has the same user profile. A key that isn't bound can only be attached to a Workspace that has no user profile.

### Errors

Any method can also return the general [HTTP errors](https://platform.claude.com/docs/en/api/errors?sdk=http).

Each code below is the value of `error.details.error_code` in the response body.

- `external_key_in_workspace_policy` (HTTP status 400)

  The External Key can't be deleted or reconfigured while the organization's Workspace Policy lists it as an allowed key.

- `sandbox_egress_restricted` (HTTP status 403)

  The request came from a Claude sandbox with restricted network access, which is not allowed to make this request. Send it from outside the sandbox, or from a sandbox with unrestricted network access.

### Example

```bash
curl https://api.anthropic.com/v1/organizations/external_keys/$EXTERNAL_KEY_ID \
    -H 'Content-Type: application/json' \
    -H 'anthropic-version: 2026-10-21' \
    -H "Authorization: Bearer $ANTHROPIC_API_KEY" \
    -d '{}'
```

#### Response (200)

```json
{
  "id": "ekey_01SDCCSbTxrXDpWc1phhtcfK",
  "attachment": {
    "type": "attached"
  },
  "created_at": "2024-10-30T23:58:27.427722Z",
  "display_name": "prod-us-key",
  "geo": "us",
  "provider_config": {
    "kms_arn": "arn:aws:kms:us-east-1:111122223333:key/abcd1234-5678-90ab-cdef-000011112222",
    "type": "aws",
    "region": "us-east-1",
    "role_arn": "arn:aws:iam::111122223333:role/anthropic-cmek"
  },
  "type": "external_key",
  "updated_at": "2024-10-30T23:58:27.427722Z",
  "user_profile_id": "uprof_01SDCCSbTxrXDpWc1phhtcfK"
}
```

### Example (Claude Platform on AWS)

```bash
curl https://aws-external-anthropic.$AWS_REGION.api.aws/v1/organizations/external_keys/$EXTERNAL_KEY_ID \
    -H 'Content-Type: application/json' \
    -H 'anthropic-version: 2026-10-21' \
    --aws-sigv4 "aws:amz:$AWS_REGION:aws-external-anthropic" \
    --user "$AWS_ACCESS_KEY_ID:$AWS_SECRET_ACCESS_KEY" \
    -H "x-amz-security-token: $AWS_SESSION_TOKEN" \
    -H "anthropic-workspace-id: $ANTHROPIC_AWS_WORKSPACE_ID" \
    -d '{}'
```

### Example (Google Cloud, Anthropic managed)

```bash
curl https://claude.googleapis.com/v1/projects/$ANTHROPIC_GOOGLE_CLOUD_PROJECT/locations/global/claudeOrganization/invoke/v1/organizations/external_keys/$EXTERNAL_KEY_ID \
    -H 'Content-Type: application/json' \
    -H 'anthropic-version: 2026-10-21' \
    -H "Authorization: Bearer $(gcloud auth application-default print-access-token)" \
    -d '{}'
```

## Delete External Key

**DELETE** `/v1/organizations/external_keys/{external_key_id}`

Delete an external key config.

The request is rejected if any workspace still references this config.

### Path parameters

- `external_key_id: string`

  ID of the External Key.

  maxLength: 2048

### Headers

- `"anthropic-version": optional string`

  The version of the Claude API you want to use.

  Read more about versioning and our version history [here](https://platform.claude.com/docs/en/api/versioning?sdk=http).

### Returns

- `type: "external_key_deleted"`

  default: external_key_deleted

- `external_key_id: string`

  ID of the deleted External Key.

- `id: string`

  **Deprecated**: Use `external_key_id` instead; `id` always has the same value.

  ID of the deleted External Key.

### Errors

Any method can also return the general [HTTP errors](https://platform.claude.com/docs/en/api/errors?sdk=http).

Each code below is the value of `error.details.error_code` in the response body.

- `external_key_in_workspace_policy` (HTTP status 400)

  The External Key can't be deleted or reconfigured while the organization's Workspace Policy lists it as an allowed key.

- `sandbox_egress_restricted` (HTTP status 403)

  The request came from a Claude sandbox with restricted network access, which is not allowed to make this request. Send it from outside the sandbox, or from a sandbox with unrestricted network access.

### Example

```bash
curl https://api.anthropic.com/v1/organizations/external_keys/$EXTERNAL_KEY_ID \
    -X DELETE \
    -H 'anthropic-version: 2026-10-21' \
    -H "Authorization: Bearer $ANTHROPIC_API_KEY"
```

#### Response (200)

```json
{
  "id": "ekey_01AbCdEfGhIjKlMnOpQrStUv",
  "external_key_id": "ekey_01AbCdEfGhIjKlMnOpQrStUv",
  "type": "external_key_deleted"
}
```

### Example (Claude Platform on AWS)

```bash
curl https://aws-external-anthropic.$AWS_REGION.api.aws/v1/organizations/external_keys/$EXTERNAL_KEY_ID \
    -X DELETE \
    -H 'anthropic-version: 2026-10-21' \
    --aws-sigv4 "aws:amz:$AWS_REGION:aws-external-anthropic" \
    --user "$AWS_ACCESS_KEY_ID:$AWS_SECRET_ACCESS_KEY" \
    -H "x-amz-security-token: $AWS_SESSION_TOKEN" \
    -H "anthropic-workspace-id: $ANTHROPIC_AWS_WORKSPACE_ID"
```

### Example (Google Cloud, Anthropic managed)

```bash
curl https://claude.googleapis.com/v1/projects/$ANTHROPIC_GOOGLE_CLOUD_PROJECT/locations/global/claudeOrganization/invoke/v1/organizations/external_keys/$EXTERNAL_KEY_ID \
    -X DELETE \
    -H 'anthropic-version: 2026-10-21' \
    -H "Authorization: Bearer $(gcloud auth application-default print-access-token)"
```

## Validate External Key

**POST** `/v1/organizations/external_keys/{external_key_id}/validate`

Validate an external key config against the customer's KMS.

Anthropic performs an encrypt/decrypt roundtrip against the configured
KMS key and waits up to 30 seconds for the result. The response status is
`success` if the roundtrip succeeded, or `failure` with an error
message if it failed or timed out.

### Path parameters

- `external_key_id: string`

  ID of the External Key.

  maxLength: 2048

### Headers

- `"anthropic-version": optional string`

  The version of the Claude API you want to use.

  Read more about versioning and our version history [here](https://platform.claude.com/docs/en/api/versioning?sdk=http).

### Returns

- `type: "external_key_validation"`

  default: external_key_validation

- `error: string or null`

  Error message when status is `failure`. Null otherwise.

- `status: "failure" or "success"`

  `success` — encrypt/decrypt roundtrip succeeded. `failure` — the roundtrip failed or timed out; see `error`.

  - `"failure"`

  - `"success"`

### Errors

Any method can also return the general [HTTP errors](https://platform.claude.com/docs/en/api/errors?sdk=http).

Each code below is the value of `error.details.error_code` in the response body.

- `sandbox_egress_restricted` (HTTP status 403)

  The request came from a Claude sandbox with restricted network access, which is not allowed to make this request. Send it from outside the sandbox, or from a sandbox with unrestricted network access.

### Example

```bash
curl https://api.anthropic.com/v1/organizations/external_keys/$EXTERNAL_KEY_ID/validate \
    -X POST \
    -H 'Content-Length: 0' \
    -H 'anthropic-version: 2026-10-21' \
    -H "Authorization: Bearer $ANTHROPIC_API_KEY"
```

#### Response (200)

```json
{
  "error": "error",
  "status": "failure",
  "type": "external_key_validation"
}
```

### Example (Google Cloud, Anthropic managed)

```bash
curl https://claude.googleapis.com/v1/projects/$ANTHROPIC_GOOGLE_CLOUD_PROJECT/locations/global/claudeOrganization/invoke/v1/organizations/external_keys/$EXTERNAL_KEY_ID/validate \
    -X POST \
    -H 'Content-Length: 0' \
    -H 'anthropic-version: 2026-10-21' \
    -H "Authorization: Bearer $(gcloud auth application-default print-access-token)"
```

## Domain types

### Beta AWS External Key Config

- `BetaAWSExternalKeyConfig object`

  - `type: "aws"`

  - `kms_arn: string`

    Full ARN of the AWS KMS key. On Claude Platform on AWS, alias ARNs are rejected, and your organization's own key must be a single-Region key.

    maxLength: 2048

  - `region: optional string or null`

    AWS region. Derived from `kms_arn` if omitted.

  - `role_arn: optional string or null`

    **Deprecated**: Leave this field out.

    IAM role ARN. This field is ignored.

### Beta Azure External Key Config

- `BetaAzureExternalKeyConfig object`

  - `type: "azure"`

  - `key_name: string`

    Name of the key within the vault.

  - `tenant_id: string`

    Azure AD tenant ID.

  - `vault_uri: string`

    Key Vault data-plane URI — `https://{vault-name}.vault.azure.net` or `https://{hsm-name}.managedhsm.azure.net`.

  - `client_id: optional string or null`

    Azure AD application (client) ID. Omit to use Anthropic's multitenant app. Provide only if using a single-tenant app registration in the customer's directory.

### Beta Azure External Key Config Param

- `BetaAzureExternalKeyConfigParam object`

  Azure Key Vault provider configuration.

  - `type: "azure"`

  - `key_name: string`

    Name of the key within the vault.

  - `tenant_id: string`

    Azure AD tenant ID.

  - `vault_uri: string`

    Key Vault data-plane URI — `https://{vault-name}.vault.azure.net` or `https://{hsm-name}.managedhsm.azure.net`.

  - `client_id: optional string or null`

    Azure AD application (client) ID. Omit to use Anthropic's multitenant app. Provide only if using a single-tenant app registration in the customer's directory.

### Beta External Key

- `BetaExternalKey object`

  CMEK external key config belonging to the caller's organization.

  Configs are organization-scoped. Workspaces attach to a config; once any
  workspace references it, the provider fields become effectively immutable
  (existing encrypted data needs the config for decrypt).

  - `type: "external_key"`

    default: external_key

  - `id: string`

    Identifier of the external key config: a tagged ID prefixed `ekey_`, or, on Claude Platform on AWS, an AWS KMS key's ARN.

  - `attachment: BetaExternalKeyAttachedAttachment or BetaExternalKeyUnattachedAttachment`

    Whether any workspace uses this config to encrypt its data — counting live and archived workspaces (an archived workspace's data remains encrypted under the config), excluding deleted ones. Only an attached config is used by the encryption path; an `unattached` config is inert and can be deleted.

    - `BetaExternalKeyAttachedAttachment object`

      - `type: "attached"`

        default: attached

    - `BetaExternalKeyUnattachedAttachment object`

      - `type: "unattached"`

        default: unattached

  - `created_at: string`

    format: date-time

  - `display_name: string or null`

    Human-friendly display name. Null if none was set.

  - `geo: string`

    Data residency geo. Selects the region this key is used in.

  - `provider_config: BetaAWSExternalKeyConfig or BetaGCPExternalKeyConfig or BetaAzureExternalKeyConfig`

    KMS provider identity and auth coordinates.

    - `BetaAWSExternalKeyConfig object`

      - `type: "aws"`

      - `kms_arn: string`

        Full ARN of the AWS KMS key. On Claude Platform on AWS, alias ARNs are rejected, and your organization's own key must be a single-Region key.

        maxLength: 2048

      - `region: optional string or null`

        AWS region. Derived from `kms_arn` if omitted.

      - `role_arn: optional string or null`

        **Deprecated**: Leave this field out.

        IAM role ARN. This field is ignored.

    - `BetaGCPExternalKeyConfig object`

      - `type: "gcp"`

      - `key_name: string`

        Full resource name of the Cloud KMS key.

    - `BetaAzureExternalKeyConfig object`

      - `type: "azure"`

      - `key_name: string`

        Name of the key within the vault.

      - `tenant_id: string`

        Azure AD tenant ID.

      - `vault_uri: string`

        Key Vault data-plane URI — `https://{vault-name}.vault.azure.net` or `https://{hsm-name}.managedhsm.azure.net`.

      - `client_id: optional string or null`

        Azure AD application (client) ID. Omit to use Anthropic's multitenant app. Provide only if using a single-tenant app registration in the customer's directory.

  - `updated_at: string`

    format: date-time

  - `user_profile_id: string or null`

    ID of the user profile the key is bound to, or null if the key is not bound to one. A key bound to a user profile can only be attached to a Workspace that has the same user profile. A key that isn't bound can only be attached to a Workspace that has no user profile.

### Beta External Key Attached Attachment

- `BetaExternalKeyAttachedAttachment object`

  - `type: "attached"`

    default: attached

### Beta External Key Unattached Attachment

- `BetaExternalKeyUnattachedAttachment object`

  - `type: "unattached"`

    default: unattached

### Beta GCP External Key Config

- `BetaGCPExternalKeyConfig object`

  - `type: "gcp"`

  - `key_name: string`

    Full resource name of the Cloud KMS key.

### External Key Delete Response

- `ExternalKeyDeleteResponse object`

  - `type: "external_key_deleted"`

    default: external_key_deleted

  - `external_key_id: string`

    ID of the deleted External Key.

  - `id: string`

    **Deprecated**: Use `external_key_id` instead; `id` always has the same value.

    ID of the deleted External Key.

### External Key Validate Response

- `ExternalKeyValidateResponse object`

  Result of a validation roundtrip against the customer's KMS.

  HTTP 200 for both outcomes — the operation completed; `status` says
  whether the key works.

  - `type: "external_key_validation"`

    default: external_key_validation

  - `error: string or null`

    Error message when status is `failure`. Null otherwise.

  - `status: "failure" or "success"`

    `success` — encrypt/decrypt roundtrip succeeded. `failure` — the roundtrip failed or timed out; see `error`.

    - `"failure"`

    - `"success"`