---
title: External Storage
url: https://platform.claude.com/docs/en/api/beta/organization/external_storage
---

# External Storage

## Create External Storage

**POST** `/v1/organizations/external_storage`

Register a bucket in the organization's own cloud account. It is saved
as `pending_configuration` and verified when activated.

### Headers

- `"anthropic-version": optional string`

  The version of the Claude API you want to use.

  Read more about versioning and our version history [here](https://platform.claude.com/docs/en/api/versioning?sdk=http).

- `"anthropic-beta": array of AnthropicBeta`

  This endpoint is in beta: requests must send `efs-2026-10-01` in this header.

  - `string`

  - `"computer-use-2024-10-22"`

  - `"computer-use-2025-01-24"`

  - `"output-128k-2025-02-19"`

  - `"mcp-client-2025-04-04"`

  - `"mcp-client-2025-11-20"`

  - `"dev-full-thinking-2025-05-14"`

  - `"interleaved-thinking-2025-05-14"`

  - `"code-execution-2025-05-22"`

  - `"context-1m-2025-08-07"`

  - `"context-management-2025-06-27"`

  - `"model-context-window-exceeded-2025-08-26"`

  - `"fast-mode-2026-02-01"`

  - `"output-300k-2026-03-24"`

  - `"user-profiles-2026-03-24"`

  - `"user-profiles-2026-08-18"`

  - `"user-profiles-2026-09-04"`

  - `"advisor-tool-2026-03-01"`

  - `"managed-agents-2026-04-01"`

  - `"dreaming-2026-04-21"`

  - `"thinking-token-count-2026-05-13"`

  - `"server-side-fallback-2026-06-01"`

  - `"server-side-fallback-2026-07-01"`

  - `"fallback-credit-2026-06-01"`

  - `"fallback-credit-2026-07-01"`

  - `"agent-memory-2026-07-22"`

  - `"mid-conversation-tool-changes-2026-07-01"`

  - `"compact-2026-01-12"`

  - `"computer-use-2025-11-24"`

  - `"mcp-tunnels-2026-06-22"`

  - `"structured-outputs-2025-11-13"`

  - `"task-budgets-2026-03-13"`

  - `"thinking-display-updates-2026-08-18"`

  - `"mid-conversation-output-config-2026-07-01"`

  - `"thinking-binding-controls-2026-08-01"`

  - `"mid-conversation-system-clear-at-2026-08-21"`

  - `"compact-2026-09-04"`

  - `"inline-tools-2026-09-15"`

  - `"mcp-client-2026-09-15"`

  - `"ce-plugins-2026-09-01"`

  - `"spend-limit-reads-2026-09-26"`

  - `"telemetry-destinations-2026-08-11"`

  - `"webhooks-2026-10-07"`

  - `"admin-user-sign-out-2026-10-08"`

  - `"message-threads-2026-08-12"`

  - `"analytics-usage-cost-2026-08-24"`

  - `"experimental-claude-tag-2026-10-21"`

  - `"admin-ip-allowlist-2026-10-22"`

  - `"ce-claude-code-managed-settings-2026-10-06"`

  - `"ce-connectors-2026-09-16"`

  - `"ce-project-tags-2026-10-09"`

  - `"efs-2026-10-01"`

  - `"google-managed-data-controls-2026-09-01"`

  - `"mcp-client-2026-11-21"`

  - `"platform-efs-attestation-2026-11-05"`

  - `"resumption-2026-10-08"`

  - `"thinking-display-titles-2026-12-01"`

  - `"user-profiles-billing-2026-10-01"`

### Body parameters

- `provider_config: BetaAWSExternalStorageConfigParam or BetaGCPExternalStorageConfigParam`

  - `BetaAWSExternalStorageConfigParam object`

    An Amazon S3 bucket.

    - `type: "aws"`

    - `account_id: string`

      12-digit ID of the AWS account that owns the bucket.

    - `bucket_name: string`

      The bucket's name, without `s3://`: 3 to 63 lower-case letters, digits and hyphens, starting and ending with a letter or digit.

    - `region: string`

      The bucket's AWS region. Activating the storage fails if Anthropic can't use buckets in that region.

  - `BetaGCPExternalStorageConfigParam object`

    A Google Cloud Storage bucket.

    - `type: "gcp"`

    - `bucket_name: string`

      The bucket's name, without `gs://`: 3 to 63 lower-case letters, digits and hyphens, starting and ending with a letter or digit. It can't start with `goog` or contain `google`.

    - `project_number: string`

      Project number, not project ID, of the Google Cloud project that holds the bucket.

    - `region: string`

      The bucket's Google Cloud region, such as `us-east5`: one of the single regions that the setup guide lists. Dual-regions and multi-regions aren't supported.

- `display_name: optional string or null`

  Human-friendly display name.

  minLength: 1, maxLength: 255

- `user_profile_id: optional string or null`

  The user profile to bind the storage to. It can't be changed later. The storage can be attached only to Workspaces with this profile, and the bucket's setup must name the same ID.

### Returns

- `BetaExternalStorage object`

  A storage bucket in the organization's own cloud account. Anthropic writes
  inference data to it from each Workspace it is attached to.

  - `type: "external_storage"`

    default: external_storage

  - `id: string`

    The External Storage ID, which starts with `estrg_`. Through Claude Platform on AWS, storage whose `provider_config.type` is `aws` has its bucket ARN as its ID instead: `arn:<partition>:s3:::<bucket_name>`, where `<partition>` is the partition of the bucket's region.

  - `created_at: string`

    format: date-time

  - `display_name: string or null`

    Human-friendly display name. Null if none was set.

  - `provider_config: BetaAWSExternalStorageConfig or BetaGCPExternalStorageConfig`

    - `BetaAWSExternalStorageConfig object`

      An Amazon S3 bucket.

      - `type: "aws"`

        default: aws

      - `account_id: string`

        12-digit ID of the AWS account that owns the bucket.

      - `bucket_name: string`

        The bucket's name, without `s3://`.

      - `region: string`

        The bucket's AWS region.

    - `BetaGCPExternalStorageConfig object`

      A Google Cloud Storage bucket.

      - `type: "gcp"`

        default: gcp

      - `bucket_name: string`

        The bucket's name, without `gs://`.

      - `project_number: string`

        Number of the Google Cloud project that holds the bucket.

      - `region: string`

        The bucket's Google Cloud region.

  - `setup_template_version: string or null`

    The version of Anthropic's setup template whose IAM role names this storage was found to use at activation. Null if no version was recorded, as for storage not yet activated or not on S3.

  - `status: BetaPendingConfigurationExternalStorageStatus or BetaAvailableExternalStorageStatus or BetaActiveExternalStorageStatus or BetaDrainingExternalStorageStatus`

    - `BetaPendingConfigurationExternalStorageStatus object`

      The storage isn't verified yet.

      - `type: "pending_configuration"`

        default: pending_configuration

    - `BetaAvailableExternalStorageStatus object`

      The storage is verified, no Workspace has it attached, and Anthropic doesn't use
      the bucket.

      - `type: "available"`

        default: available

      - `healthy: boolean`

        Whether the bucket passed its latest recorded check. It can stay `true` after the bucket stops working, so don't use it for monitoring.

      - `last_checked_at: string`

        When the bucket's latest recorded check ran, in RFC 3339.

        format: date-time

    - `BetaActiveExternalStorageStatus object`

      At least one Workspace has the storage attached.

      - `type: "active"`

        default: active

      - `healthy: boolean`

        Whether the bucket passed its latest recorded check. It can stay `true` after the bucket stops working, so don't use it for monitoring.

      - `last_checked_at: string`

        When the bucket's latest recorded check ran, in RFC 3339.

        format: date-time

    - `BetaDrainingExternalStorageStatus object`

      No Workspace has the storage attached. A Workspace can attach it again, unless
      `removal_started` is true.

      - `type: "draining"`

        default: draining

      - `healthy: boolean`

        Whether the bucket passed its latest recorded check. It can stay `true` after the bucket stops working, so don't use it for monitoring.

      - `last_checked_at: string`

        When the bucket's latest recorded check ran, in RFC 3339.

        format: date-time

      - `removal_started: boolean`

        True once a delete has started removing this storage, which can't be undone. It then can't be attached, and another delete finishes the removal.

        default: false

  - `updated_at: string`

    format: date-time

  - `user_profile_id: string or null`

    The user profile the storage is bound to, or null.

### Errors

Any method can also return the general [HTTP errors](https://platform.claude.com/docs/en/api/errors?sdk=http).

Each code below is the value of `error.details.error_code` in the response body.

- `access_transparency_required` (HTTP status 400)

  The request needs Access Transparency, which is off, and can't turn it on. The error's `message` says what to do next.

- `grant_required` (HTTP status 400)

  Anthropic has not approved External Storage for the organization, for the Workspace or, for storage bound to a user profile, for that user profile. Contact your Anthropic account team.

- `organization_not_eligible` (HTTP status 400)

  The feature isn't offered to this organization. The error's `message` names the kind of organization or, when it names none, says to contact your Anthropic account team.

- `provider_not_allowed` (HTTP status 400)

  The request can't use External Storage on this cloud provider. The error's message says why.

- `unsupported_region` (HTTP status 400)

  `provider_config.region` is not a region where External Storage is available.

- `user_profile_not_found` (HTTP status 400)

  The request depends on a user profile that does not exist in the organization or is no longer active. The request either names this user profile by ID, or names a resource, such as an External Key, that is bound to it.

- `sandbox_egress_restricted` (HTTP status 403)

  The request came from a Claude sandbox with restricted network access, which is not allowed to make this request. Send it from outside the sandbox, or from a sandbox with unrestricted network access.

- `storage_already_registered` (HTTP status 409)

  The organization already has External Storage for this bucket that it has not deleted. List the organization's External Storage to find it.

- `authorization_check_unavailable` (HTTP status 503)

  One of the organization's approvals from Anthropic could not be read right now, so nothing was done. Retry, after the `Retry-After` delay if the response gives one.

### Example

```bash
curl https://api.anthropic.com/v1/organizations/external_storage \
    -H 'Content-Type: application/json' \
    -H 'anthropic-version: 2026-10-21' \
    -H 'anthropic-beta: efs-2026-10-01' \
    -H "Authorization: Bearer $ANTHROPIC_API_KEY" \
    -d '{
          "provider_config": {
            "account_id": "111122223333",
            "bucket_name": "acme-safety-retention",
            "region": "us-east-1",
            "type": "aws"
          },
          "user_profile_id": "uprof_01SDCCSbTxrXDpWc1phhtcfK"
        }'
```

#### Response (200)

```json
{
  "id": "estrg_01SDCCSbTxrXDpWc1phhtcfK",
  "created_at": "2024-10-30T23:58:27.427722Z",
  "display_name": "display_name",
  "provider_config": {
    "account_id": "111122223333",
    "bucket_name": "acme-safety-retention",
    "region": "us-east-1",
    "type": "aws"
  },
  "setup_template_version": "2",
  "status": {
    "type": "pending_configuration"
  },
  "type": "external_storage",
  "updated_at": "2024-10-30T23:58:27.427722Z",
  "user_profile_id": "uprof_01SDCCSbTxrXDpWc1phhtcfK"
}
```

### Example (Claude Platform on AWS)

```bash
curl https://aws-external-anthropic.$AWS_REGION.api.aws/v1/organizations/external_storage \
    -H 'Content-Type: application/json' \
    -H 'anthropic-version: 2026-10-21' \
    -H 'anthropic-beta: efs-2026-10-01' \
    --aws-sigv4 "aws:amz:$AWS_REGION:aws-external-anthropic" \
    --user "$AWS_ACCESS_KEY_ID:$AWS_SECRET_ACCESS_KEY" \
    -H "x-amz-security-token: $AWS_SESSION_TOKEN" \
    -H "anthropic-workspace-id: $ANTHROPIC_AWS_WORKSPACE_ID" \
    -d '{
          "provider_config": {
            "account_id": "111122223333",
            "bucket_name": "acme-safety-retention",
            "region": "us-east-1",
            "type": "aws"
          },
          "user_profile_id": "uprof_01SDCCSbTxrXDpWc1phhtcfK"
        }'
```

## List External Storage

**GET** `/v1/organizations/external_storage`

List the organization's External Storage, newest first.

### Query parameters

- `limit: optional number`

  Number of results per page.

  default: 20, minimum: 1, maximum: 1000

- `page: optional string`

  Opaque cursor from a previous response's `next_page`.

- `"user_profile_ids[]": optional array of string`

  Returns only External Storage bound to one of these user profile IDs (`uprof_...`). An empty entry matches storage bound to no user profile. At most 10 entries, counting repeats.

  maxItems: 10

### Headers

- `"anthropic-version": optional string`

  The version of the Claude API you want to use.

  Read more about versioning and our version history [here](https://platform.claude.com/docs/en/api/versioning?sdk=http).

- `"anthropic-beta": array of AnthropicBeta`

  This endpoint is in beta: requests must send `efs-2026-10-01` in this header.

  - `string`

  - `"computer-use-2024-10-22"`

  - `"computer-use-2025-01-24"`

  - `"output-128k-2025-02-19"`

  - `"mcp-client-2025-04-04"`

  - `"mcp-client-2025-11-20"`

  - `"dev-full-thinking-2025-05-14"`

  - `"interleaved-thinking-2025-05-14"`

  - `"code-execution-2025-05-22"`

  - `"context-1m-2025-08-07"`

  - `"context-management-2025-06-27"`

  - `"model-context-window-exceeded-2025-08-26"`

  - `"fast-mode-2026-02-01"`

  - `"output-300k-2026-03-24"`

  - `"user-profiles-2026-03-24"`

  - `"user-profiles-2026-08-18"`

  - `"user-profiles-2026-09-04"`

  - `"advisor-tool-2026-03-01"`

  - `"managed-agents-2026-04-01"`

  - `"dreaming-2026-04-21"`

  - `"thinking-token-count-2026-05-13"`

  - `"server-side-fallback-2026-06-01"`

  - `"server-side-fallback-2026-07-01"`

  - `"fallback-credit-2026-06-01"`

  - `"fallback-credit-2026-07-01"`

  - `"agent-memory-2026-07-22"`

  - `"mid-conversation-tool-changes-2026-07-01"`

  - `"compact-2026-01-12"`

  - `"computer-use-2025-11-24"`

  - `"mcp-tunnels-2026-06-22"`

  - `"structured-outputs-2025-11-13"`

  - `"task-budgets-2026-03-13"`

  - `"thinking-display-updates-2026-08-18"`

  - `"mid-conversation-output-config-2026-07-01"`

  - `"thinking-binding-controls-2026-08-01"`

  - `"mid-conversation-system-clear-at-2026-08-21"`

  - `"compact-2026-09-04"`

  - `"inline-tools-2026-09-15"`

  - `"mcp-client-2026-09-15"`

  - `"ce-plugins-2026-09-01"`

  - `"spend-limit-reads-2026-09-26"`

  - `"telemetry-destinations-2026-08-11"`

  - `"webhooks-2026-10-07"`

  - `"admin-user-sign-out-2026-10-08"`

  - `"message-threads-2026-08-12"`

  - `"analytics-usage-cost-2026-08-24"`

  - `"experimental-claude-tag-2026-10-21"`

  - `"admin-ip-allowlist-2026-10-22"`

  - `"ce-claude-code-managed-settings-2026-10-06"`

  - `"ce-connectors-2026-09-16"`

  - `"ce-project-tags-2026-10-09"`

  - `"efs-2026-10-01"`

  - `"google-managed-data-controls-2026-09-01"`

  - `"mcp-client-2026-11-21"`

  - `"platform-efs-attestation-2026-11-05"`

  - `"resumption-2026-10-08"`

  - `"thinking-display-titles-2026-12-01"`

  - `"user-profiles-billing-2026-10-01"`

### Returns

- `data: array of BetaExternalStorage`

  - `type: "external_storage"`

    default: external_storage

  - `id: string`

    The External Storage ID, which starts with `estrg_`. Through Claude Platform on AWS, storage whose `provider_config.type` is `aws` has its bucket ARN as its ID instead: `arn:<partition>:s3:::<bucket_name>`, where `<partition>` is the partition of the bucket's region.

  - `created_at: string`

    format: date-time

  - `display_name: string or null`

    Human-friendly display name. Null if none was set.

  - `provider_config: BetaAWSExternalStorageConfig or BetaGCPExternalStorageConfig`

    - `BetaAWSExternalStorageConfig object`

      An Amazon S3 bucket.

      - `type: "aws"`

        default: aws

      - `account_id: string`

        12-digit ID of the AWS account that owns the bucket.

      - `bucket_name: string`

        The bucket's name, without `s3://`.

      - `region: string`

        The bucket's AWS region.

    - `BetaGCPExternalStorageConfig object`

      A Google Cloud Storage bucket.

      - `type: "gcp"`

        default: gcp

      - `bucket_name: string`

        The bucket's name, without `gs://`.

      - `project_number: string`

        Number of the Google Cloud project that holds the bucket.

      - `region: string`

        The bucket's Google Cloud region.

  - `setup_template_version: string or null`

    The version of Anthropic's setup template whose IAM role names this storage was found to use at activation. Null if no version was recorded, as for storage not yet activated or not on S3.

  - `status: BetaPendingConfigurationExternalStorageStatus or BetaAvailableExternalStorageStatus or BetaActiveExternalStorageStatus or BetaDrainingExternalStorageStatus`

    - `BetaPendingConfigurationExternalStorageStatus object`

      The storage isn't verified yet.

      - `type: "pending_configuration"`

        default: pending_configuration

    - `BetaAvailableExternalStorageStatus object`

      The storage is verified, no Workspace has it attached, and Anthropic doesn't use
      the bucket.

      - `type: "available"`

        default: available

      - `healthy: boolean`

        Whether the bucket passed its latest recorded check. It can stay `true` after the bucket stops working, so don't use it for monitoring.

      - `last_checked_at: string`

        When the bucket's latest recorded check ran, in RFC 3339.

        format: date-time

    - `BetaActiveExternalStorageStatus object`

      At least one Workspace has the storage attached.

      - `type: "active"`

        default: active

      - `healthy: boolean`

        Whether the bucket passed its latest recorded check. It can stay `true` after the bucket stops working, so don't use it for monitoring.

      - `last_checked_at: string`

        When the bucket's latest recorded check ran, in RFC 3339.

        format: date-time

    - `BetaDrainingExternalStorageStatus object`

      No Workspace has the storage attached. A Workspace can attach it again, unless
      `removal_started` is true.

      - `type: "draining"`

        default: draining

      - `healthy: boolean`

        Whether the bucket passed its latest recorded check. It can stay `true` after the bucket stops working, so don't use it for monitoring.

      - `last_checked_at: string`

        When the bucket's latest recorded check ran, in RFC 3339.

        format: date-time

      - `removal_started: boolean`

        True once a delete has started removing this storage, which can't be undone. It then can't be attached, and another delete finishes the removal.

        default: false

  - `updated_at: string`

    format: date-time

  - `user_profile_id: string or null`

    The user profile the storage is bound to, or null.

- `next_page: string or null`

  Opaque cursor for the next page, or null if no more results. Pass as `?page=` to fetch the next page.

### Example

```bash
curl https://api.anthropic.com/v1/organizations/external_storage \
    -H 'anthropic-version: 2026-10-21' \
    -H 'anthropic-beta: efs-2026-10-01' \
    -H "Authorization: Bearer $ANTHROPIC_API_KEY"
```

#### Response (200)

```json
{
  "data": [
    {
      "id": "estrg_01SDCCSbTxrXDpWc1phhtcfK",
      "created_at": "2024-10-30T23:58:27.427722Z",
      "display_name": "display_name",
      "provider_config": {
        "account_id": "111122223333",
        "bucket_name": "acme-safety-retention",
        "region": "us-east-1",
        "type": "aws"
      },
      "setup_template_version": "2",
      "status": {
        "type": "pending_configuration"
      },
      "type": "external_storage",
      "updated_at": "2024-10-30T23:58:27.427722Z",
      "user_profile_id": "uprof_01SDCCSbTxrXDpWc1phhtcfK"
    }
  ],
  "next_page": "next_page"
}
```

### Example (Claude Platform on AWS)

```bash
curl https://aws-external-anthropic.$AWS_REGION.api.aws/v1/organizations/external_storage \
    -H 'anthropic-version: 2026-10-21' \
    -H 'anthropic-beta: efs-2026-10-01' \
    --aws-sigv4 "aws:amz:$AWS_REGION:aws-external-anthropic" \
    --user "$AWS_ACCESS_KEY_ID:$AWS_SECRET_ACCESS_KEY" \
    -H "x-amz-security-token: $AWS_SESSION_TOKEN" \
    -H "anthropic-workspace-id: $ANTHROPIC_AWS_WORKSPACE_ID"
```

## Get External Storage

**GET** `/v1/organizations/external_storage/{external_storage_id}`

Get one External Storage in the organization.

### Path parameters

- `external_storage_id: string`

  The External Storage ID, which starts with `estrg_`. Through Claude Platform on AWS, storage whose `provider_config.type` is `aws` has its bucket ARN as its ID instead: `arn:<partition>:s3:::<bucket_name>`, where `<partition>` is the partition of the bucket's region.

### Headers

- `"anthropic-version": optional string`

  The version of the Claude API you want to use.

  Read more about versioning and our version history [here](https://platform.claude.com/docs/en/api/versioning?sdk=http).

- `"anthropic-beta": array of AnthropicBeta`

  This endpoint is in beta: requests must send `efs-2026-10-01` in this header.

  - `string`

  - `"computer-use-2024-10-22"`

  - `"computer-use-2025-01-24"`

  - `"output-128k-2025-02-19"`

  - `"mcp-client-2025-04-04"`

  - `"mcp-client-2025-11-20"`

  - `"dev-full-thinking-2025-05-14"`

  - `"interleaved-thinking-2025-05-14"`

  - `"code-execution-2025-05-22"`

  - `"context-1m-2025-08-07"`

  - `"context-management-2025-06-27"`

  - `"model-context-window-exceeded-2025-08-26"`

  - `"fast-mode-2026-02-01"`

  - `"output-300k-2026-03-24"`

  - `"user-profiles-2026-03-24"`

  - `"user-profiles-2026-08-18"`

  - `"user-profiles-2026-09-04"`

  - `"advisor-tool-2026-03-01"`

  - `"managed-agents-2026-04-01"`

  - `"dreaming-2026-04-21"`

  - `"thinking-token-count-2026-05-13"`

  - `"server-side-fallback-2026-06-01"`

  - `"server-side-fallback-2026-07-01"`

  - `"fallback-credit-2026-06-01"`

  - `"fallback-credit-2026-07-01"`

  - `"agent-memory-2026-07-22"`

  - `"mid-conversation-tool-changes-2026-07-01"`

  - `"compact-2026-01-12"`

  - `"computer-use-2025-11-24"`

  - `"mcp-tunnels-2026-06-22"`

  - `"structured-outputs-2025-11-13"`

  - `"task-budgets-2026-03-13"`

  - `"thinking-display-updates-2026-08-18"`

  - `"mid-conversation-output-config-2026-07-01"`

  - `"thinking-binding-controls-2026-08-01"`

  - `"mid-conversation-system-clear-at-2026-08-21"`

  - `"compact-2026-09-04"`

  - `"inline-tools-2026-09-15"`

  - `"mcp-client-2026-09-15"`

  - `"ce-plugins-2026-09-01"`

  - `"spend-limit-reads-2026-09-26"`

  - `"telemetry-destinations-2026-08-11"`

  - `"webhooks-2026-10-07"`

  - `"admin-user-sign-out-2026-10-08"`

  - `"message-threads-2026-08-12"`

  - `"analytics-usage-cost-2026-08-24"`

  - `"experimental-claude-tag-2026-10-21"`

  - `"admin-ip-allowlist-2026-10-22"`

  - `"ce-claude-code-managed-settings-2026-10-06"`

  - `"ce-connectors-2026-09-16"`

  - `"ce-project-tags-2026-10-09"`

  - `"efs-2026-10-01"`

  - `"google-managed-data-controls-2026-09-01"`

  - `"mcp-client-2026-11-21"`

  - `"platform-efs-attestation-2026-11-05"`

  - `"resumption-2026-10-08"`

  - `"thinking-display-titles-2026-12-01"`

  - `"user-profiles-billing-2026-10-01"`

### Returns

- `BetaExternalStorage object`

  A storage bucket in the organization's own cloud account. Anthropic writes
  inference data to it from each Workspace it is attached to.

  - `type: "external_storage"`

    default: external_storage

  - `id: string`

    The External Storage ID, which starts with `estrg_`. Through Claude Platform on AWS, storage whose `provider_config.type` is `aws` has its bucket ARN as its ID instead: `arn:<partition>:s3:::<bucket_name>`, where `<partition>` is the partition of the bucket's region.

  - `created_at: string`

    format: date-time

  - `display_name: string or null`

    Human-friendly display name. Null if none was set.

  - `provider_config: BetaAWSExternalStorageConfig or BetaGCPExternalStorageConfig`

    - `BetaAWSExternalStorageConfig object`

      An Amazon S3 bucket.

      - `type: "aws"`

        default: aws

      - `account_id: string`

        12-digit ID of the AWS account that owns the bucket.

      - `bucket_name: string`

        The bucket's name, without `s3://`.

      - `region: string`

        The bucket's AWS region.

    - `BetaGCPExternalStorageConfig object`

      A Google Cloud Storage bucket.

      - `type: "gcp"`

        default: gcp

      - `bucket_name: string`

        The bucket's name, without `gs://`.

      - `project_number: string`

        Number of the Google Cloud project that holds the bucket.

      - `region: string`

        The bucket's Google Cloud region.

  - `setup_template_version: string or null`

    The version of Anthropic's setup template whose IAM role names this storage was found to use at activation. Null if no version was recorded, as for storage not yet activated or not on S3.

  - `status: BetaPendingConfigurationExternalStorageStatus or BetaAvailableExternalStorageStatus or BetaActiveExternalStorageStatus or BetaDrainingExternalStorageStatus`

    - `BetaPendingConfigurationExternalStorageStatus object`

      The storage isn't verified yet.

      - `type: "pending_configuration"`

        default: pending_configuration

    - `BetaAvailableExternalStorageStatus object`

      The storage is verified, no Workspace has it attached, and Anthropic doesn't use
      the bucket.

      - `type: "available"`

        default: available

      - `healthy: boolean`

        Whether the bucket passed its latest recorded check. It can stay `true` after the bucket stops working, so don't use it for monitoring.

      - `last_checked_at: string`

        When the bucket's latest recorded check ran, in RFC 3339.

        format: date-time

    - `BetaActiveExternalStorageStatus object`

      At least one Workspace has the storage attached.

      - `type: "active"`

        default: active

      - `healthy: boolean`

        Whether the bucket passed its latest recorded check. It can stay `true` after the bucket stops working, so don't use it for monitoring.

      - `last_checked_at: string`

        When the bucket's latest recorded check ran, in RFC 3339.

        format: date-time

    - `BetaDrainingExternalStorageStatus object`

      No Workspace has the storage attached. A Workspace can attach it again, unless
      `removal_started` is true.

      - `type: "draining"`

        default: draining

      - `healthy: boolean`

        Whether the bucket passed its latest recorded check. It can stay `true` after the bucket stops working, so don't use it for monitoring.

      - `last_checked_at: string`

        When the bucket's latest recorded check ran, in RFC 3339.

        format: date-time

      - `removal_started: boolean`

        True once a delete has started removing this storage, which can't be undone. It then can't be attached, and another delete finishes the removal.

        default: false

  - `updated_at: string`

    format: date-time

  - `user_profile_id: string or null`

    The user profile the storage is bound to, or null.

### Errors

Any method can also return the general [HTTP errors](https://platform.claude.com/docs/en/api/errors?sdk=http).

Each code below is the value of `error.details.error_code` in the response body.

- `invalid_storage_arn` (HTTP status 400)

  On Claude Platform on AWS, the External Storage ID in the request is neither a bucket ARN nor an `estrg_` ID, or is the `estrg_` ID of AWS storage. Name AWS storage by its bucket ARN, `arn:<partition>:s3:::<bucket_name>`, which responses return as its `id`.

### Example

```bash
curl https://api.anthropic.com/v1/organizations/external_storage/$EXTERNAL_STORAGE_ID \
    -H 'anthropic-version: 2026-10-21' \
    -H 'anthropic-beta: efs-2026-10-01' \
    -H "Authorization: Bearer $ANTHROPIC_API_KEY"
```

#### Response (200)

```json
{
  "id": "estrg_01SDCCSbTxrXDpWc1phhtcfK",
  "created_at": "2024-10-30T23:58:27.427722Z",
  "display_name": "display_name",
  "provider_config": {
    "account_id": "111122223333",
    "bucket_name": "acme-safety-retention",
    "region": "us-east-1",
    "type": "aws"
  },
  "setup_template_version": "2",
  "status": {
    "type": "pending_configuration"
  },
  "type": "external_storage",
  "updated_at": "2024-10-30T23:58:27.427722Z",
  "user_profile_id": "uprof_01SDCCSbTxrXDpWc1phhtcfK"
}
```

### Example (Claude Platform on AWS)

```bash
curl https://aws-external-anthropic.$AWS_REGION.api.aws/v1/organizations/external_storage/$EXTERNAL_STORAGE_ID \
    -H 'anthropic-version: 2026-10-21' \
    -H 'anthropic-beta: efs-2026-10-01' \
    --aws-sigv4 "aws:amz:$AWS_REGION:aws-external-anthropic" \
    --user "$AWS_ACCESS_KEY_ID:$AWS_SECRET_ACCESS_KEY" \
    -H "x-amz-security-token: $AWS_SESSION_TOKEN" \
    -H "anthropic-workspace-id: $ANTHROPIC_AWS_WORKSPACE_ID"
```

## Update External Storage

**POST** `/v1/organizations/external_storage/{external_storage_id}`

Rename External Storage or clear its name, in any status.

### Path parameters

- `external_storage_id: string`

  The External Storage ID, which starts with `estrg_`. Through Claude Platform on AWS, storage whose `provider_config.type` is `aws` has its bucket ARN as its ID instead: `arn:<partition>:s3:::<bucket_name>`, where `<partition>` is the partition of the bucket's region.

### Headers

- `"anthropic-version": optional string`

  The version of the Claude API you want to use.

  Read more about versioning and our version history [here](https://platform.claude.com/docs/en/api/versioning?sdk=http).

- `"anthropic-beta": array of AnthropicBeta`

  This endpoint is in beta: requests must send `efs-2026-10-01` in this header.

  - `string`

  - `"computer-use-2024-10-22"`

  - `"computer-use-2025-01-24"`

  - `"output-128k-2025-02-19"`

  - `"mcp-client-2025-04-04"`

  - `"mcp-client-2025-11-20"`

  - `"dev-full-thinking-2025-05-14"`

  - `"interleaved-thinking-2025-05-14"`

  - `"code-execution-2025-05-22"`

  - `"context-1m-2025-08-07"`

  - `"context-management-2025-06-27"`

  - `"model-context-window-exceeded-2025-08-26"`

  - `"fast-mode-2026-02-01"`

  - `"output-300k-2026-03-24"`

  - `"user-profiles-2026-03-24"`

  - `"user-profiles-2026-08-18"`

  - `"user-profiles-2026-09-04"`

  - `"advisor-tool-2026-03-01"`

  - `"managed-agents-2026-04-01"`

  - `"dreaming-2026-04-21"`

  - `"thinking-token-count-2026-05-13"`

  - `"server-side-fallback-2026-06-01"`

  - `"server-side-fallback-2026-07-01"`

  - `"fallback-credit-2026-06-01"`

  - `"fallback-credit-2026-07-01"`

  - `"agent-memory-2026-07-22"`

  - `"mid-conversation-tool-changes-2026-07-01"`

  - `"compact-2026-01-12"`

  - `"computer-use-2025-11-24"`

  - `"mcp-tunnels-2026-06-22"`

  - `"structured-outputs-2025-11-13"`

  - `"task-budgets-2026-03-13"`

  - `"thinking-display-updates-2026-08-18"`

  - `"mid-conversation-output-config-2026-07-01"`

  - `"thinking-binding-controls-2026-08-01"`

  - `"mid-conversation-system-clear-at-2026-08-21"`

  - `"compact-2026-09-04"`

  - `"inline-tools-2026-09-15"`

  - `"mcp-client-2026-09-15"`

  - `"ce-plugins-2026-09-01"`

  - `"spend-limit-reads-2026-09-26"`

  - `"telemetry-destinations-2026-08-11"`

  - `"webhooks-2026-10-07"`

  - `"admin-user-sign-out-2026-10-08"`

  - `"message-threads-2026-08-12"`

  - `"analytics-usage-cost-2026-08-24"`

  - `"experimental-claude-tag-2026-10-21"`

  - `"admin-ip-allowlist-2026-10-22"`

  - `"ce-claude-code-managed-settings-2026-10-06"`

  - `"ce-connectors-2026-09-16"`

  - `"ce-project-tags-2026-10-09"`

  - `"efs-2026-10-01"`

  - `"google-managed-data-controls-2026-09-01"`

  - `"mcp-client-2026-11-21"`

  - `"platform-efs-attestation-2026-11-05"`

  - `"resumption-2026-10-08"`

  - `"thinking-display-titles-2026-12-01"`

  - `"user-profiles-billing-2026-10-01"`

### Body parameters

- `display_name: string or null`

  Human-friendly display name; null clears it.

  minLength: 1, maxLength: 255

### Returns

- `BetaExternalStorage object`

  A storage bucket in the organization's own cloud account. Anthropic writes
  inference data to it from each Workspace it is attached to.

  - `type: "external_storage"`

    default: external_storage

  - `id: string`

    The External Storage ID, which starts with `estrg_`. Through Claude Platform on AWS, storage whose `provider_config.type` is `aws` has its bucket ARN as its ID instead: `arn:<partition>:s3:::<bucket_name>`, where `<partition>` is the partition of the bucket's region.

  - `created_at: string`

    format: date-time

  - `display_name: string or null`

    Human-friendly display name. Null if none was set.

  - `provider_config: BetaAWSExternalStorageConfig or BetaGCPExternalStorageConfig`

    - `BetaAWSExternalStorageConfig object`

      An Amazon S3 bucket.

      - `type: "aws"`

        default: aws

      - `account_id: string`

        12-digit ID of the AWS account that owns the bucket.

      - `bucket_name: string`

        The bucket's name, without `s3://`.

      - `region: string`

        The bucket's AWS region.

    - `BetaGCPExternalStorageConfig object`

      A Google Cloud Storage bucket.

      - `type: "gcp"`

        default: gcp

      - `bucket_name: string`

        The bucket's name, without `gs://`.

      - `project_number: string`

        Number of the Google Cloud project that holds the bucket.

      - `region: string`

        The bucket's Google Cloud region.

  - `setup_template_version: string or null`

    The version of Anthropic's setup template whose IAM role names this storage was found to use at activation. Null if no version was recorded, as for storage not yet activated or not on S3.

  - `status: BetaPendingConfigurationExternalStorageStatus or BetaAvailableExternalStorageStatus or BetaActiveExternalStorageStatus or BetaDrainingExternalStorageStatus`

    - `BetaPendingConfigurationExternalStorageStatus object`

      The storage isn't verified yet.

      - `type: "pending_configuration"`

        default: pending_configuration

    - `BetaAvailableExternalStorageStatus object`

      The storage is verified, no Workspace has it attached, and Anthropic doesn't use
      the bucket.

      - `type: "available"`

        default: available

      - `healthy: boolean`

        Whether the bucket passed its latest recorded check. It can stay `true` after the bucket stops working, so don't use it for monitoring.

      - `last_checked_at: string`

        When the bucket's latest recorded check ran, in RFC 3339.

        format: date-time

    - `BetaActiveExternalStorageStatus object`

      At least one Workspace has the storage attached.

      - `type: "active"`

        default: active

      - `healthy: boolean`

        Whether the bucket passed its latest recorded check. It can stay `true` after the bucket stops working, so don't use it for monitoring.

      - `last_checked_at: string`

        When the bucket's latest recorded check ran, in RFC 3339.

        format: date-time

    - `BetaDrainingExternalStorageStatus object`

      No Workspace has the storage attached. A Workspace can attach it again, unless
      `removal_started` is true.

      - `type: "draining"`

        default: draining

      - `healthy: boolean`

        Whether the bucket passed its latest recorded check. It can stay `true` after the bucket stops working, so don't use it for monitoring.

      - `last_checked_at: string`

        When the bucket's latest recorded check ran, in RFC 3339.

        format: date-time

      - `removal_started: boolean`

        True once a delete has started removing this storage, which can't be undone. It then can't be attached, and another delete finishes the removal.

        default: false

  - `updated_at: string`

    format: date-time

  - `user_profile_id: string or null`

    The user profile the storage is bound to, or null.

### Errors

Any method can also return the general [HTTP errors](https://platform.claude.com/docs/en/api/errors?sdk=http).

Each code below is the value of `error.details.error_code` in the response body.

- `invalid_storage_arn` (HTTP status 400)

  On Claude Platform on AWS, the External Storage ID in the request is neither a bucket ARN nor an `estrg_` ID, or is the `estrg_` ID of AWS storage. Name AWS storage by its bucket ARN, `arn:<partition>:s3:::<bucket_name>`, which responses return as its `id`.

- `sandbox_egress_restricted` (HTTP status 403)

  The request came from a Claude sandbox with restricted network access, which is not allowed to make this request. Send it from outside the sandbox, or from a sandbox with unrestricted network access.

### Example

```bash
curl https://api.anthropic.com/v1/organizations/external_storage/$EXTERNAL_STORAGE_ID \
    -H 'Content-Type: application/json' \
    -H 'anthropic-version: 2026-10-21' \
    -H 'anthropic-beta: efs-2026-10-01' \
    -H "Authorization: Bearer $ANTHROPIC_API_KEY" \
    -d '{
          "display_name": "x"
        }'
```

#### Response (200)

```json
{
  "id": "estrg_01SDCCSbTxrXDpWc1phhtcfK",
  "created_at": "2024-10-30T23:58:27.427722Z",
  "display_name": "display_name",
  "provider_config": {
    "account_id": "111122223333",
    "bucket_name": "acme-safety-retention",
    "region": "us-east-1",
    "type": "aws"
  },
  "setup_template_version": "2",
  "status": {
    "type": "pending_configuration"
  },
  "type": "external_storage",
  "updated_at": "2024-10-30T23:58:27.427722Z",
  "user_profile_id": "uprof_01SDCCSbTxrXDpWc1phhtcfK"
}
```

### Example (Claude Platform on AWS)

```bash
curl https://aws-external-anthropic.$AWS_REGION.api.aws/v1/organizations/external_storage/$EXTERNAL_STORAGE_ID \
    -H 'Content-Type: application/json' \
    -H 'anthropic-version: 2026-10-21' \
    -H 'anthropic-beta: efs-2026-10-01' \
    --aws-sigv4 "aws:amz:$AWS_REGION:aws-external-anthropic" \
    --user "$AWS_ACCESS_KEY_ID:$AWS_SECRET_ACCESS_KEY" \
    -H "x-amz-security-token: $AWS_SESSION_TOKEN" \
    -H "anthropic-workspace-id: $ANTHROPIC_AWS_WORKSPACE_ID" \
    -d '{
          "display_name": "x"
        }'
```

## Delete External Storage

**DELETE** `/v1/organizations/external_storage/{external_storage_id}`

Delete External Storage. Storage that is pending configuration, available, or active
but never attached is deleted at once, unless an Enterprise Frontier Safeguards workspace
policy lists it. Other storage gets a 400 that says what to do next. On `draining`
storage that 400 can mean this delete started a removal that can't be undone. To check,
get the storage: if `status.removal_started` is true, delete it again later to finish.

### Path parameters

- `external_storage_id: string`

  The External Storage ID, which starts with `estrg_`. Through Claude Platform on AWS, storage whose `provider_config.type` is `aws` has its bucket ARN as its ID instead: `arn:<partition>:s3:::<bucket_name>`, where `<partition>` is the partition of the bucket's region.

### Headers

- `"anthropic-version": optional string`

  The version of the Claude API you want to use.

  Read more about versioning and our version history [here](https://platform.claude.com/docs/en/api/versioning?sdk=http).

- `"anthropic-beta": array of AnthropicBeta`

  This endpoint is in beta: requests must send `efs-2026-10-01` in this header.

  - `string`

  - `"computer-use-2024-10-22"`

  - `"computer-use-2025-01-24"`

  - `"output-128k-2025-02-19"`

  - `"mcp-client-2025-04-04"`

  - `"mcp-client-2025-11-20"`

  - `"dev-full-thinking-2025-05-14"`

  - `"interleaved-thinking-2025-05-14"`

  - `"code-execution-2025-05-22"`

  - `"context-1m-2025-08-07"`

  - `"context-management-2025-06-27"`

  - `"model-context-window-exceeded-2025-08-26"`

  - `"fast-mode-2026-02-01"`

  - `"output-300k-2026-03-24"`

  - `"user-profiles-2026-03-24"`

  - `"user-profiles-2026-08-18"`

  - `"user-profiles-2026-09-04"`

  - `"advisor-tool-2026-03-01"`

  - `"managed-agents-2026-04-01"`

  - `"dreaming-2026-04-21"`

  - `"thinking-token-count-2026-05-13"`

  - `"server-side-fallback-2026-06-01"`

  - `"server-side-fallback-2026-07-01"`

  - `"fallback-credit-2026-06-01"`

  - `"fallback-credit-2026-07-01"`

  - `"agent-memory-2026-07-22"`

  - `"mid-conversation-tool-changes-2026-07-01"`

  - `"compact-2026-01-12"`

  - `"computer-use-2025-11-24"`

  - `"mcp-tunnels-2026-06-22"`

  - `"structured-outputs-2025-11-13"`

  - `"task-budgets-2026-03-13"`

  - `"thinking-display-updates-2026-08-18"`

  - `"mid-conversation-output-config-2026-07-01"`

  - `"thinking-binding-controls-2026-08-01"`

  - `"mid-conversation-system-clear-at-2026-08-21"`

  - `"compact-2026-09-04"`

  - `"inline-tools-2026-09-15"`

  - `"mcp-client-2026-09-15"`

  - `"ce-plugins-2026-09-01"`

  - `"spend-limit-reads-2026-09-26"`

  - `"telemetry-destinations-2026-08-11"`

  - `"webhooks-2026-10-07"`

  - `"admin-user-sign-out-2026-10-08"`

  - `"message-threads-2026-08-12"`

  - `"analytics-usage-cost-2026-08-24"`

  - `"experimental-claude-tag-2026-10-21"`

  - `"admin-ip-allowlist-2026-10-22"`

  - `"ce-claude-code-managed-settings-2026-10-06"`

  - `"ce-connectors-2026-09-16"`

  - `"ce-project-tags-2026-10-09"`

  - `"efs-2026-10-01"`

  - `"google-managed-data-controls-2026-09-01"`

  - `"mcp-client-2026-11-21"`

  - `"platform-efs-attestation-2026-11-05"`

  - `"resumption-2026-10-08"`

  - `"thinking-display-titles-2026-12-01"`

  - `"user-profiles-billing-2026-10-01"`

### Returns

- `BetaDeletedExternalStorage object`

  - `type: "external_storage_deleted"`

    default: external_storage_deleted

  - `external_storage_id: string`

    The External Storage ID, which starts with `estrg_`. Through Claude Platform on AWS, storage whose `provider_config.type` is `aws` has its bucket ARN as its ID instead: `arn:<partition>:s3:::<bucket_name>`, where `<partition>` is the partition of the bucket's region.

  - `id: string`

    **Deprecated**: Use `external_storage_id` instead; `id` always has the same value.

    The External Storage ID, which starts with `estrg_`. Through Claude Platform on AWS, storage whose `provider_config.type` is `aws` has its bucket ARN as its ID instead: `arn:<partition>:s3:::<bucket_name>`, where `<partition>` is the partition of the bucket's region.

### Errors

Any method can also return the general [HTTP errors](https://platform.claude.com/docs/en/api/errors?sdk=http).

Each code below is the value of `error.details.error_code` in the response body.

- `external_storage_in_use` (HTTP status 400)

  The External Storage is `active` or `draining`, so this delete didn't erase it. The message says what to do next. On `draining` storage this delete may have started a removal that can't be undone: get the storage and read `status.removal_started`.

- `external_storage_in_workspace_policy` (HTTP status 400)

  The External Storage can't be deleted while an Enterprise Frontier Safeguards workspace policy lists it as allowed storage.

- `invalid_storage_arn` (HTTP status 400)

  On Claude Platform on AWS, the External Storage ID in the request is neither a bucket ARN nor an `estrg_` ID, or is the `estrg_` ID of AWS storage. Name AWS storage by its bucket ARN, `arn:<partition>:s3:::<bucket_name>`, which responses return as its `id`.

- `sandbox_egress_restricted` (HTTP status 403)

  The request came from a Claude sandbox with restricted network access, which is not allowed to make this request. Send it from outside the sandbox, or from a sandbox with unrestricted network access.

### Example

```bash
curl https://api.anthropic.com/v1/organizations/external_storage/$EXTERNAL_STORAGE_ID \
    -X DELETE \
    -H 'anthropic-version: 2026-10-21' \
    -H 'anthropic-beta: efs-2026-10-01' \
    -H "Authorization: Bearer $ANTHROPIC_API_KEY"
```

#### Response (200)

```json
{
  "id": "estrg_01SDCCSbTxrXDpWc1phhtcfK",
  "external_storage_id": "estrg_01SDCCSbTxrXDpWc1phhtcfK",
  "type": "external_storage_deleted"
}
```

### Example (Claude Platform on AWS)

```bash
curl https://aws-external-anthropic.$AWS_REGION.api.aws/v1/organizations/external_storage/$EXTERNAL_STORAGE_ID \
    -X DELETE \
    -H 'anthropic-version: 2026-10-21' \
    -H 'anthropic-beta: efs-2026-10-01' \
    --aws-sigv4 "aws:amz:$AWS_REGION:aws-external-anthropic" \
    --user "$AWS_ACCESS_KEY_ID:$AWS_SECRET_ACCESS_KEY" \
    -H "x-amz-security-token: $AWS_SESSION_TOKEN" \
    -H "anthropic-workspace-id: $ANTHROPIC_AWS_WORKSPACE_ID"
```

## Activate External Storage

**POST** `/v1/organizations/external_storage/{external_storage_id}/activate`

Verify pending External Storage and make it available. Storage that is
already available, active or draining comes back unchanged, without any
check.

### Path parameters

- `external_storage_id: string`

  The External Storage ID, which starts with `estrg_`. Through Claude Platform on AWS, storage whose `provider_config.type` is `aws` has its bucket ARN as its ID instead: `arn:<partition>:s3:::<bucket_name>`, where `<partition>` is the partition of the bucket's region.

### Headers

- `"anthropic-version": optional string`

  The version of the Claude API you want to use.

  Read more about versioning and our version history [here](https://platform.claude.com/docs/en/api/versioning?sdk=http).

- `"anthropic-beta": array of AnthropicBeta`

  This endpoint is in beta: requests must send `efs-2026-10-01` in this header.

  - `string`

  - `"computer-use-2024-10-22"`

  - `"computer-use-2025-01-24"`

  - `"output-128k-2025-02-19"`

  - `"mcp-client-2025-04-04"`

  - `"mcp-client-2025-11-20"`

  - `"dev-full-thinking-2025-05-14"`

  - `"interleaved-thinking-2025-05-14"`

  - `"code-execution-2025-05-22"`

  - `"context-1m-2025-08-07"`

  - `"context-management-2025-06-27"`

  - `"model-context-window-exceeded-2025-08-26"`

  - `"fast-mode-2026-02-01"`

  - `"output-300k-2026-03-24"`

  - `"user-profiles-2026-03-24"`

  - `"user-profiles-2026-08-18"`

  - `"user-profiles-2026-09-04"`

  - `"advisor-tool-2026-03-01"`

  - `"managed-agents-2026-04-01"`

  - `"dreaming-2026-04-21"`

  - `"thinking-token-count-2026-05-13"`

  - `"server-side-fallback-2026-06-01"`

  - `"server-side-fallback-2026-07-01"`

  - `"fallback-credit-2026-06-01"`

  - `"fallback-credit-2026-07-01"`

  - `"agent-memory-2026-07-22"`

  - `"mid-conversation-tool-changes-2026-07-01"`

  - `"compact-2026-01-12"`

  - `"computer-use-2025-11-24"`

  - `"mcp-tunnels-2026-06-22"`

  - `"structured-outputs-2025-11-13"`

  - `"task-budgets-2026-03-13"`

  - `"thinking-display-updates-2026-08-18"`

  - `"mid-conversation-output-config-2026-07-01"`

  - `"thinking-binding-controls-2026-08-01"`

  - `"mid-conversation-system-clear-at-2026-08-21"`

  - `"compact-2026-09-04"`

  - `"inline-tools-2026-09-15"`

  - `"mcp-client-2026-09-15"`

  - `"ce-plugins-2026-09-01"`

  - `"spend-limit-reads-2026-09-26"`

  - `"telemetry-destinations-2026-08-11"`

  - `"webhooks-2026-10-07"`

  - `"admin-user-sign-out-2026-10-08"`

  - `"message-threads-2026-08-12"`

  - `"analytics-usage-cost-2026-08-24"`

  - `"experimental-claude-tag-2026-10-21"`

  - `"admin-ip-allowlist-2026-10-22"`

  - `"ce-claude-code-managed-settings-2026-10-06"`

  - `"ce-connectors-2026-09-16"`

  - `"ce-project-tags-2026-10-09"`

  - `"efs-2026-10-01"`

  - `"google-managed-data-controls-2026-09-01"`

  - `"mcp-client-2026-11-21"`

  - `"platform-efs-attestation-2026-11-05"`

  - `"resumption-2026-10-08"`

  - `"thinking-display-titles-2026-12-01"`

  - `"user-profiles-billing-2026-10-01"`

### Returns

- `BetaExternalStorage object`

  A storage bucket in the organization's own cloud account. Anthropic writes
  inference data to it from each Workspace it is attached to.

  - `type: "external_storage"`

    default: external_storage

  - `id: string`

    The External Storage ID, which starts with `estrg_`. Through Claude Platform on AWS, storage whose `provider_config.type` is `aws` has its bucket ARN as its ID instead: `arn:<partition>:s3:::<bucket_name>`, where `<partition>` is the partition of the bucket's region.

  - `created_at: string`

    format: date-time

  - `display_name: string or null`

    Human-friendly display name. Null if none was set.

  - `provider_config: BetaAWSExternalStorageConfig or BetaGCPExternalStorageConfig`

    - `BetaAWSExternalStorageConfig object`

      An Amazon S3 bucket.

      - `type: "aws"`

        default: aws

      - `account_id: string`

        12-digit ID of the AWS account that owns the bucket.

      - `bucket_name: string`

        The bucket's name, without `s3://`.

      - `region: string`

        The bucket's AWS region.

    - `BetaGCPExternalStorageConfig object`

      A Google Cloud Storage bucket.

      - `type: "gcp"`

        default: gcp

      - `bucket_name: string`

        The bucket's name, without `gs://`.

      - `project_number: string`

        Number of the Google Cloud project that holds the bucket.

      - `region: string`

        The bucket's Google Cloud region.

  - `setup_template_version: string or null`

    The version of Anthropic's setup template whose IAM role names this storage was found to use at activation. Null if no version was recorded, as for storage not yet activated or not on S3.

  - `status: BetaPendingConfigurationExternalStorageStatus or BetaAvailableExternalStorageStatus or BetaActiveExternalStorageStatus or BetaDrainingExternalStorageStatus`

    - `BetaPendingConfigurationExternalStorageStatus object`

      The storage isn't verified yet.

      - `type: "pending_configuration"`

        default: pending_configuration

    - `BetaAvailableExternalStorageStatus object`

      The storage is verified, no Workspace has it attached, and Anthropic doesn't use
      the bucket.

      - `type: "available"`

        default: available

      - `healthy: boolean`

        Whether the bucket passed its latest recorded check. It can stay `true` after the bucket stops working, so don't use it for monitoring.

      - `last_checked_at: string`

        When the bucket's latest recorded check ran, in RFC 3339.

        format: date-time

    - `BetaActiveExternalStorageStatus object`

      At least one Workspace has the storage attached.

      - `type: "active"`

        default: active

      - `healthy: boolean`

        Whether the bucket passed its latest recorded check. It can stay `true` after the bucket stops working, so don't use it for monitoring.

      - `last_checked_at: string`

        When the bucket's latest recorded check ran, in RFC 3339.

        format: date-time

    - `BetaDrainingExternalStorageStatus object`

      No Workspace has the storage attached. A Workspace can attach it again, unless
      `removal_started` is true.

      - `type: "draining"`

        default: draining

      - `healthy: boolean`

        Whether the bucket passed its latest recorded check. It can stay `true` after the bucket stops working, so don't use it for monitoring.

      - `last_checked_at: string`

        When the bucket's latest recorded check ran, in RFC 3339.

        format: date-time

      - `removal_started: boolean`

        True once a delete has started removing this storage, which can't be undone. It then can't be attached, and another delete finishes the removal.

        default: false

  - `updated_at: string`

    format: date-time

  - `user_profile_id: string or null`

    The user profile the storage is bound to, or null.

### Errors

Any method can also return the general [HTTP errors](https://platform.claude.com/docs/en/api/errors?sdk=http).

Each code below is the value of `error.details.error_code` in the response body.

- `grant_required` (HTTP status 400)

  Anthropic has not approved External Storage for the organization, for the Workspace or, for storage bound to a user profile, for that user profile. Contact your Anthropic account team.

- `invalid_storage_arn` (HTTP status 400)

  On Claude Platform on AWS, the External Storage ID in the request is neither a bucket ARN nor an `estrg_` ID, or is the `estrg_` ID of AWS storage. Name AWS storage by its bucket ARN, `arn:<partition>:s3:::<bucket_name>`, which responses return as its `id`.

- `organization_not_eligible` (HTTP status 400)

  The feature isn't offered to this organization. The error's `message` names the kind of organization or, when it names none, says to contact your Anthropic account team.

- `provider_not_allowed` (HTTP status 400)

  The request can't use External Storage on this cloud provider. The error's message says why.

- `storage_verification_failed` (HTTP status 400)

  The External Storage failed verification, so the request changed nothing. `failed_checks` lists what to fix.

- `user_profile_not_found` (HTTP status 400)

  The request depends on a user profile that does not exist in the organization or is no longer active. The request either names this user profile by ID, or names a resource, such as an External Key, that is bound to it.

- `sandbox_egress_restricted` (HTTP status 403)

  The request came from a Claude sandbox with restricted network access, which is not allowed to make this request. Send it from outside the sandbox, or from a sandbox with unrestricted network access.

- `authorization_check_unavailable` (HTTP status 503)

  One of the organization's approvals from Anthropic could not be read right now, so nothing was done. Retry, after the `Retry-After` delay if the response gives one.

### Example

```bash
curl https://api.anthropic.com/v1/organizations/external_storage/$EXTERNAL_STORAGE_ID/activate \
    -X POST \
    -H 'Content-Length: 0' \
    -H 'anthropic-version: 2026-10-21' \
    -H 'anthropic-beta: efs-2026-10-01' \
    -H "Authorization: Bearer $ANTHROPIC_API_KEY"
```

#### Response (200)

```json
{
  "id": "estrg_01SDCCSbTxrXDpWc1phhtcfK",
  "created_at": "2024-10-30T23:58:27.427722Z",
  "display_name": "display_name",
  "provider_config": {
    "account_id": "111122223333",
    "bucket_name": "acme-safety-retention",
    "region": "us-east-1",
    "type": "aws"
  },
  "setup_template_version": "2",
  "status": {
    "type": "pending_configuration"
  },
  "type": "external_storage",
  "updated_at": "2024-10-30T23:58:27.427722Z",
  "user_profile_id": "uprof_01SDCCSbTxrXDpWc1phhtcfK"
}
```

### Example (Claude Platform on AWS)

```bash
curl https://aws-external-anthropic.$AWS_REGION.api.aws/v1/organizations/external_storage/$EXTERNAL_STORAGE_ID/activate \
    -X POST \
    -H 'anthropic-version: 2026-10-21' \
    -H 'anthropic-beta: efs-2026-10-01' \
    --aws-sigv4 "aws:amz:$AWS_REGION:aws-external-anthropic" \
    --user "$AWS_ACCESS_KEY_ID:$AWS_SECRET_ACCESS_KEY" \
    -H "x-amz-security-token: $AWS_SESSION_TOKEN" \
    -H "anthropic-workspace-id: $ANTHROPIC_AWS_WORKSPACE_ID"
```

## Domain types

### Beta Active External Storage Status

- `BetaActiveExternalStorageStatus object`

  At least one Workspace has the storage attached.

  - `type: "active"`

    default: active

  - `healthy: boolean`

    Whether the bucket passed its latest recorded check. It can stay `true` after the bucket stops working, so don't use it for monitoring.

  - `last_checked_at: string`

    When the bucket's latest recorded check ran, in RFC 3339.

    format: date-time

### Beta Available External Storage Status

- `BetaAvailableExternalStorageStatus object`

  The storage is verified, no Workspace has it attached, and Anthropic doesn't use
  the bucket.

  - `type: "available"`

    default: available

  - `healthy: boolean`

    Whether the bucket passed its latest recorded check. It can stay `true` after the bucket stops working, so don't use it for monitoring.

  - `last_checked_at: string`

    When the bucket's latest recorded check ran, in RFC 3339.

    format: date-time

### Beta AWS External Storage Config

- `BetaAWSExternalStorageConfig object`

  An Amazon S3 bucket.

  - `type: "aws"`

    default: aws

  - `account_id: string`

    12-digit ID of the AWS account that owns the bucket.

  - `bucket_name: string`

    The bucket's name, without `s3://`.

  - `region: string`

    The bucket's AWS region.

### Beta AWS External Storage Config Param

- `BetaAWSExternalStorageConfigParam object`

  An Amazon S3 bucket.

  - `type: "aws"`

  - `account_id: string`

    12-digit ID of the AWS account that owns the bucket.

  - `bucket_name: string`

    The bucket's name, without `s3://`: 3 to 63 lower-case letters, digits and hyphens, starting and ending with a letter or digit.

  - `region: string`

    The bucket's AWS region. Activating the storage fails if Anthropic can't use buckets in that region.

### Beta Deleted External Storage

- `BetaDeletedExternalStorage object`

  - `type: "external_storage_deleted"`

    default: external_storage_deleted

  - `external_storage_id: string`

    The External Storage ID, which starts with `estrg_`. Through Claude Platform on AWS, storage whose `provider_config.type` is `aws` has its bucket ARN as its ID instead: `arn:<partition>:s3:::<bucket_name>`, where `<partition>` is the partition of the bucket's region.

  - `id: string`

    **Deprecated**: Use `external_storage_id` instead; `id` always has the same value.

    The External Storage ID, which starts with `estrg_`. Through Claude Platform on AWS, storage whose `provider_config.type` is `aws` has its bucket ARN as its ID instead: `arn:<partition>:s3:::<bucket_name>`, where `<partition>` is the partition of the bucket's region.

### Beta Draining External Storage Status

- `BetaDrainingExternalStorageStatus object`

  No Workspace has the storage attached. A Workspace can attach it again, unless
  `removal_started` is true.

  - `type: "draining"`

    default: draining

  - `healthy: boolean`

    Whether the bucket passed its latest recorded check. It can stay `true` after the bucket stops working, so don't use it for monitoring.

  - `last_checked_at: string`

    When the bucket's latest recorded check ran, in RFC 3339.

    format: date-time

  - `removal_started: boolean`

    True once a delete has started removing this storage, which can't be undone. It then can't be attached, and another delete finishes the removal.

    default: false

### Beta External Storage

- `BetaExternalStorage object`

  A storage bucket in the organization's own cloud account. Anthropic writes
  inference data to it from each Workspace it is attached to.

  - `type: "external_storage"`

    default: external_storage

  - `id: string`

    The External Storage ID, which starts with `estrg_`. Through Claude Platform on AWS, storage whose `provider_config.type` is `aws` has its bucket ARN as its ID instead: `arn:<partition>:s3:::<bucket_name>`, where `<partition>` is the partition of the bucket's region.

  - `created_at: string`

    format: date-time

  - `display_name: string or null`

    Human-friendly display name. Null if none was set.

  - `provider_config: BetaAWSExternalStorageConfig or BetaGCPExternalStorageConfig`

    - `BetaAWSExternalStorageConfig object`

      An Amazon S3 bucket.

      - `type: "aws"`

        default: aws

      - `account_id: string`

        12-digit ID of the AWS account that owns the bucket.

      - `bucket_name: string`

        The bucket's name, without `s3://`.

      - `region: string`

        The bucket's AWS region.

    - `BetaGCPExternalStorageConfig object`

      A Google Cloud Storage bucket.

      - `type: "gcp"`

        default: gcp

      - `bucket_name: string`

        The bucket's name, without `gs://`.

      - `project_number: string`

        Number of the Google Cloud project that holds the bucket.

      - `region: string`

        The bucket's Google Cloud region.

  - `setup_template_version: string or null`

    The version of Anthropic's setup template whose IAM role names this storage was found to use at activation. Null if no version was recorded, as for storage not yet activated or not on S3.

  - `status: BetaPendingConfigurationExternalStorageStatus or BetaAvailableExternalStorageStatus or BetaActiveExternalStorageStatus or BetaDrainingExternalStorageStatus`

    - `BetaPendingConfigurationExternalStorageStatus object`

      The storage isn't verified yet.

      - `type: "pending_configuration"`

        default: pending_configuration

    - `BetaAvailableExternalStorageStatus object`

      The storage is verified, no Workspace has it attached, and Anthropic doesn't use
      the bucket.

      - `type: "available"`

        default: available

      - `healthy: boolean`

        Whether the bucket passed its latest recorded check. It can stay `true` after the bucket stops working, so don't use it for monitoring.

      - `last_checked_at: string`

        When the bucket's latest recorded check ran, in RFC 3339.

        format: date-time

    - `BetaActiveExternalStorageStatus object`

      At least one Workspace has the storage attached.

      - `type: "active"`

        default: active

      - `healthy: boolean`

        Whether the bucket passed its latest recorded check. It can stay `true` after the bucket stops working, so don't use it for monitoring.

      - `last_checked_at: string`

        When the bucket's latest recorded check ran, in RFC 3339.

        format: date-time

    - `BetaDrainingExternalStorageStatus object`

      No Workspace has the storage attached. A Workspace can attach it again, unless
      `removal_started` is true.

      - `type: "draining"`

        default: draining

      - `healthy: boolean`

        Whether the bucket passed its latest recorded check. It can stay `true` after the bucket stops working, so don't use it for monitoring.

      - `last_checked_at: string`

        When the bucket's latest recorded check ran, in RFC 3339.

        format: date-time

      - `removal_started: boolean`

        True once a delete has started removing this storage, which can't be undone. It then can't be attached, and another delete finishes the removal.

        default: false

  - `updated_at: string`

    format: date-time

  - `user_profile_id: string or null`

    The user profile the storage is bound to, or null.

### Beta External Storage Failed Check

- `BetaExternalStorageFailedCheck object`

  One check that an External Storage's verification failed.

  - `check: "already_registered" or "assume_role" or "bucket_empty" or 33 more`

    Name of the check that failed, such as `versioning`, for code to branch on. New names may be added; `other` is a check this API does not name. The value is a name with no data of its own.

    - `"already_registered"`

    - `"assume_role"`

    - `"bucket_empty"`

    - `"bucket_not_confirmed"`

    - `"bucket_policy"`

    - `"bucket_settings"`

    - `"default_encryption"`

    - `"deletion_policy"`

    - `"encryption"`

    - `"grant_mismatch"`

    - `"key_usable"`

    - `"kms_key_refused"`

    - `"lifecycle_no_archive"`

    - `"lifecycle_rules"`

    - `"lifecycle_template"`

    - `"location_mismatch"`

    - `"object_lock"`

    - `"other"`

    - `"ownership_enforced"`

    - `"probe_failed"`

    - `"probe_object"`

    - `"probe_storage_class"`

    - `"public_access_block"`

    - `"region"`

    - `"replication"`

    - `"request_metrics"`

    - `"request_payment"`

    - `"transcripts_support"`

    - `"trust_ingest_role"`

    - `"trust_maintenance_role"`

    - `"trust_media_erasure_role"`

    - `"trust_read_role"`

    - `"trust_transcripts_role"`

    - `"trust_transcripts_verify_role"`

    - `"trust_verify_role"`

    - `"versioning"`

  - `message: string`

    What failed and how to fix it, in plain words.

  - `role: "ingest" or "maintenance" or "media_erasure" or 4 more or null`

    The part of your access grant that the check is about, such as `ingest`: on AWS, one of the IAM roles your setup created; on Google Cloud, the grant to one of Anthropic's service accounts. `null` when the check is not about one. New names may be added. The value is a name with no data of its own.

    - `"ingest"`

    - `"maintenance"`

    - `"media_erasure"`

    - `"read"`

    - `"transcripts"`

    - `"transcripts_verify"`

    - `"verify"`

### Beta External Storage In Use Error Details

- `BetaExternalStorageInUseErrorDetails object`

  - `error_code: "external_storage_in_use"`

### Beta External Storage In Workspace Policy Error Details

- `BetaExternalStorageInWorkspacePolicyErrorDetails object`

  - `error_code: "external_storage_in_workspace_policy"`

### Beta External Storage Not Available Error Details

- `BetaExternalStorageNotAvailableErrorDetails object`

  - `error_code: "external_storage_not_available"`

### Beta GCP External Storage Config

- `BetaGCPExternalStorageConfig object`

  A Google Cloud Storage bucket.

  - `type: "gcp"`

    default: gcp

  - `bucket_name: string`

    The bucket's name, without `gs://`.

  - `project_number: string`

    Number of the Google Cloud project that holds the bucket.

  - `region: string`

    The bucket's Google Cloud region.

### Beta GCP External Storage Config Param

- `BetaGCPExternalStorageConfigParam object`

  A Google Cloud Storage bucket.

  - `type: "gcp"`

  - `bucket_name: string`

    The bucket's name, without `gs://`: 3 to 63 lower-case letters, digits and hyphens, starting and ending with a letter or digit. It can't start with `goog` or contain `google`.

  - `project_number: string`

    Project number, not project ID, of the Google Cloud project that holds the bucket.

  - `region: string`

    The bucket's Google Cloud region, such as `us-east5`: one of the single regions that the setup guide lists. Dual-regions and multi-regions aren't supported.

### Beta Grant Required Error Details

- `BetaGrantRequiredErrorDetails object`

  - `error_code: "grant_required"`

### Beta Invalid Storage ARN Error Details

- `BetaInvalidStorageARNErrorDetails object`

  - `error_code: "invalid_storage_arn"`

### Beta Pending Configuration External Storage Status

- `BetaPendingConfigurationExternalStorageStatus object`

  The storage isn't verified yet.

  - `type: "pending_configuration"`

    default: pending_configuration

### Beta Provider Not Allowed Error Details

- `BetaProviderNotAllowedErrorDetails object`

  - `error_code: "provider_not_allowed"`

### Beta Storage Already Registered Error Details

- `BetaStorageAlreadyRegisteredErrorDetails object`

  - `error_code: "storage_already_registered"`

### Beta Storage Attach Limit Reached Error Details

- `BetaStorageAttachLimitReachedErrorDetails object`

  - `error_code: "storage_attach_limit_reached"`

### Beta Storage Capacity Reached Error Details

- `BetaStorageCapacityReachedErrorDetails object`

  - `error_code: "storage_capacity_reached"`

  - `field: string`

    The request field at fault.

### Beta Storage Changed Concurrently Error Details

- `BetaStorageChangedConcurrentlyErrorDetails object`

  - `error_code: "storage_changed_concurrently"`

  - `field: string`

    The storage setting that changed.

### Beta Storage Not Attachable Error Details

- `BetaStorageNotAttachableErrorDetails object`

  - `error_code: "storage_not_attachable"`

  - `field: string`

    The request field at fault.

### Beta Storage Profile Still Required Error Details

- `BetaStorageProfileStillRequiredErrorDetails object`

  - `error_code: "storage_profile_still_required"`

### Beta Storage Verification Failed Error Details

- `BetaStorageVerificationFailedErrorDetails object`

  - `error_code: "storage_verification_failed"`

  - `failed_checks: array of BetaExternalStorageFailedCheck`

    One entry for each check that failed.

    - `check: "already_registered" or "assume_role" or "bucket_empty" or 33 more`

      Name of the check that failed, such as `versioning`, for code to branch on. New names may be added; `other` is a check this API does not name. The value is a name with no data of its own.

      - `"already_registered"`

      - `"assume_role"`

      - `"bucket_empty"`

      - `"bucket_not_confirmed"`

      - `"bucket_policy"`

      - `"bucket_settings"`

      - `"default_encryption"`

      - `"deletion_policy"`

      - `"encryption"`

      - `"grant_mismatch"`

      - `"key_usable"`

      - `"kms_key_refused"`

      - `"lifecycle_no_archive"`

      - `"lifecycle_rules"`

      - `"lifecycle_template"`

      - `"location_mismatch"`

      - `"object_lock"`

      - `"other"`

      - `"ownership_enforced"`

      - `"probe_failed"`

      - `"probe_object"`

      - `"probe_storage_class"`

      - `"public_access_block"`

      - `"region"`

      - `"replication"`

      - `"request_metrics"`

      - `"request_payment"`

      - `"transcripts_support"`

      - `"trust_ingest_role"`

      - `"trust_maintenance_role"`

      - `"trust_media_erasure_role"`

      - `"trust_read_role"`

      - `"trust_transcripts_role"`

      - `"trust_transcripts_verify_role"`

      - `"trust_verify_role"`

      - `"versioning"`

    - `message: string`

      What failed and how to fix it, in plain words.

    - `role: "ingest" or "maintenance" or "media_erasure" or 4 more or null`

      The part of your access grant that the check is about, such as `ingest`: on AWS, one of the IAM roles your setup created; on Google Cloud, the grant to one of Anthropic's service accounts. `null` when the check is not about one. New names may be added. The value is a name with no data of its own.

      - `"ingest"`

      - `"maintenance"`

      - `"media_erasure"`

      - `"read"`

      - `"transcripts"`

      - `"transcripts_verify"`

      - `"verify"`

  - `field: optional string or null`

    The request field at fault. Sent when the refused request is a Workspace's create or update.

### Beta Unsupported Region Error Details

- `BetaUnsupportedRegionErrorDetails object`

  - `error_code: "unsupported_region"`

## Errors

### external_storage_in_use

HTTP status 400

- `error_code: "external_storage_in_use"`

  The External Storage is `active` or `draining`, so this delete didn't erase it. The message says what to do next. On `draining` storage this delete may have started a removal that can't be undone: get the storage and read `status.removal_started`.

  - `details: BetaExternalStorageInUseErrorDetails`

    - `error_code: "external_storage_in_use"`

### external_storage_in_workspace_policy

HTTP status 400

- `error_code: "external_storage_in_workspace_policy"`

  The External Storage can't be deleted while an Enterprise Frontier Safeguards workspace policy lists it as allowed storage.

  - `details: BetaExternalStorageInWorkspacePolicyErrorDetails`

    - `error_code: "external_storage_in_workspace_policy"`

### external_storage_not_available

HTTP status 400

- `error_code: "external_storage_not_available"`

  External Storage isn't available for this Workspace, so only `internal` storage is accepted. The error's `message` says why.

  - `details: BetaExternalStorageNotAvailableErrorDetails`

    - `error_code: "external_storage_not_available"`

### grant_required

HTTP status 400

- `error_code: "grant_required"`

  Anthropic has not approved External Storage for the organization, for the Workspace or, for storage bound to a user profile, for that user profile. Contact your Anthropic account team.

  - `details: BetaGrantRequiredErrorDetails`

    - `error_code: "grant_required"`

### invalid_storage_arn

HTTP status 400

- `error_code: "invalid_storage_arn"`

  On Claude Platform on AWS, the External Storage ID in the request is neither a bucket ARN nor an `estrg_` ID, or is the `estrg_` ID of AWS storage. Name AWS storage by its bucket ARN, `arn:<partition>:s3:::<bucket_name>`, which responses return as its `id`.

  - `details: BetaInvalidStorageARNErrorDetails`

    - `error_code: "invalid_storage_arn"`

### provider_not_allowed

HTTP status 400

- `error_code: "provider_not_allowed"`

  The request can't use External Storage on this cloud provider. The error's message says why.

  - `details: BetaProviderNotAllowedErrorDetails`

    - `error_code: "provider_not_allowed"`

### storage_attach_limit_reached

HTTP status 400

- `error_code: "storage_attach_limit_reached"`

  The Workspace has reached its limit of 100 different External Storage resources attached over its lifetime. Detached storage counts toward the limit until it is deleted.

  - `details: BetaStorageAttachLimitReachedErrorDetails`

    - `error_code: "storage_attach_limit_reached"`

### storage_capacity_reached

HTTP status 400

- `error_code: "storage_capacity_reached"`

  Anthropic has no room for this External Storage at the moment. Contact your Anthropic account team.

  - `details: BetaStorageCapacityReachedErrorDetails`

    - `error_code: "storage_capacity_reached"`

    - `field: string`

      The request field at fault.

### storage_not_attachable

HTTP status 400

- `error_code: "storage_not_attachable"`

  This External Storage can't be attached to the setting named in `field`. The error's `message` says why.

  - `details: BetaStorageNotAttachableErrorDetails`

    - `error_code: "storage_not_attachable"`

    - `field: string`

      The request field at fault.

### storage_profile_still_required

HTTP status 400

- `error_code: "storage_profile_still_required"`

  This storage is bound to a different user profile from storage the Workspace has attached, or from active or draining storage it once had for safeguards data. Detaching storage the Workspace uses only for transcripts clears this. Detaching safeguards storage doesn't, so use a new Workspace instead.

  - `details: BetaStorageProfileStillRequiredErrorDetails`

    - `error_code: "storage_profile_still_required"`

### storage_verification_failed

HTTP status 400

- `error_code: "storage_verification_failed"`

  The External Storage failed verification, so the request changed nothing. `failed_checks` lists what to fix.

  - `details: BetaStorageVerificationFailedErrorDetails`

    - `error_code: "storage_verification_failed"`

    - `failed_checks: array of BetaExternalStorageFailedCheck`

      One entry for each check that failed.

      - `check: "already_registered" or "assume_role" or "bucket_empty" or 33 more`

        Name of the check that failed, such as `versioning`, for code to branch on. New names may be added; `other` is a check this API does not name. The value is a name with no data of its own.

        - `"already_registered"`

        - `"assume_role"`

        - `"bucket_empty"`

        - `"bucket_not_confirmed"`

        - `"bucket_policy"`

        - `"bucket_settings"`

        - `"default_encryption"`

        - `"deletion_policy"`

        - `"encryption"`

        - `"grant_mismatch"`

        - `"key_usable"`

        - `"kms_key_refused"`

        - `"lifecycle_no_archive"`

        - `"lifecycle_rules"`

        - `"lifecycle_template"`

        - `"location_mismatch"`

        - `"object_lock"`

        - `"other"`

        - `"ownership_enforced"`

        - `"probe_failed"`

        - `"probe_object"`

        - `"probe_storage_class"`

        - `"public_access_block"`

        - `"region"`

        - `"replication"`

        - `"request_metrics"`

        - `"request_payment"`

        - `"transcripts_support"`

        - `"trust_ingest_role"`

        - `"trust_maintenance_role"`

        - `"trust_media_erasure_role"`

        - `"trust_read_role"`

        - `"trust_transcripts_role"`

        - `"trust_transcripts_verify_role"`

        - `"trust_verify_role"`

        - `"versioning"`

      - `message: string`

        What failed and how to fix it, in plain words.

      - `role: "ingest" or "maintenance" or "media_erasure" or 4 more or null`

        The part of your access grant that the check is about, such as `ingest`: on AWS, one of the IAM roles your setup created; on Google Cloud, the grant to one of Anthropic's service accounts. `null` when the check is not about one. New names may be added. The value is a name with no data of its own.

        - `"ingest"`

        - `"maintenance"`

        - `"media_erasure"`

        - `"read"`

        - `"transcripts"`

        - `"transcripts_verify"`

        - `"verify"`

    - `field: optional string or null`

      The request field at fault. Sent when the refused request is a Workspace's create or update.

### unsupported_region

HTTP status 400

- `error_code: "unsupported_region"`

  `provider_config.region` is not a region where External Storage is available.

  - `details: BetaUnsupportedRegionErrorDetails`

    - `error_code: "unsupported_region"`

### storage_already_registered

HTTP status 409

- `error_code: "storage_already_registered"`

  The organization already has External Storage for this bucket that it has not deleted. List the organization's External Storage to find it.

  - `details: BetaStorageAlreadyRegisteredErrorDetails`

    - `error_code: "storage_already_registered"`

### storage_changed_concurrently

HTTP status 409

- `error_code: "storage_changed_concurrently"`

  Another request changed this storage setting while this one was running, so this request left it as it is. Read the Workspace and send the request again if you still want the change.

  - `details: BetaStorageChangedConcurrentlyErrorDetails`

    - `error_code: "storage_changed_concurrently"`

    - `field: string`

      The storage setting that changed.