---
title: Federation
url: https://platform.claude.com/docs/en/api/beta/organization/federation
---

# Federation

## Federation › Issuers

### Create Federation Issuer

**POST** `/v1/organizations/federation_issuers`

**Requires an OAuth access token with the `org:admin` scope**, from `ant auth login --scope org:admin` or a workload identity federation rule; Admin API keys are not accepted. See [Manage WIF with the Admin API](https://platform.claude.com/docs/en/manage-claude/wif-admin-api?sdk=http).

Register an OIDC issuer that Anthropic will trust for workload identity
federation in your organization.

The `jwks` field controls how the issuer's signing keys are obtained and
takes one of three shapes selected by `type`: `discovery` (resolve keys
through OIDC discovery), `explicit_url` (fetch keys from a fixed JWKS
URL), or `inline` (provide a static key set). When `jwks.type` is
`discovery` and no `discovery_base` is set, the issuer URL must be
publicly reachable over HTTPS so Anthropic can fetch the discovery
document; for `explicit_url` and `inline` modes the issuer URL is only
matched as the JWT's `iss` claim and is not fetched.

#### Headers

- `"anthropic-version": optional string`

  The version of the Claude API you want to use.

  Read more about versioning and our version history [here](https://platform.claude.com/docs/en/api/versioning?sdk=http).

- `"anthropic-beta": optional array of AnthropicBeta`

  Optional header to specify the beta version(s) you want to use.

  - `string`

  - `"computer-use-2024-10-22"`

  - `"computer-use-2025-01-24"`

  - `"output-128k-2025-02-19"`

  - `"mcp-client-2025-04-04"`

  - `"mcp-client-2025-11-20"`

  - `"dev-full-thinking-2025-05-14"`

  - `"interleaved-thinking-2025-05-14"`

  - `"code-execution-2025-05-22"`

  - `"context-1m-2025-08-07"`

  - `"context-management-2025-06-27"`

  - `"model-context-window-exceeded-2025-08-26"`

  - `"fast-mode-2026-02-01"`

  - `"output-300k-2026-03-24"`

  - `"user-profiles-2026-03-24"`

  - `"user-profiles-2026-08-18"`

  - `"user-profiles-2026-09-04"`

  - `"advisor-tool-2026-03-01"`

  - `"managed-agents-2026-04-01"`

  - `"dreaming-2026-04-21"`

  - `"thinking-token-count-2026-05-13"`

  - `"server-side-fallback-2026-06-01"`

  - `"server-side-fallback-2026-07-01"`

  - `"fallback-credit-2026-06-01"`

  - `"fallback-credit-2026-07-01"`

  - `"agent-memory-2026-07-22"`

  - `"mid-conversation-tool-changes-2026-07-01"`

  - `"compact-2026-01-12"`

  - `"computer-use-2025-11-24"`

  - `"mcp-tunnels-2026-06-22"`

  - `"structured-outputs-2025-11-13"`

  - `"task-budgets-2026-03-13"`

  - `"thinking-display-updates-2026-08-18"`

  - `"mid-conversation-output-config-2026-07-01"`

  - `"thinking-binding-controls-2026-08-01"`

  - `"mid-conversation-system-clear-at-2026-08-21"`

  - `"compact-2026-09-04"`

  - `"inline-tools-2026-09-15"`

  - `"mcp-client-2026-09-15"`

  - `"ce-plugins-2026-09-01"`

  - `"spend-limit-reads-2026-09-26"`

  - `"telemetry-destinations-2026-08-11"`

  - `"webhooks-2026-10-07"`

  - `"admin-user-sign-out-2026-10-08"`

  - `"message-threads-2026-08-12"`

  - `"analytics-usage-cost-2026-08-24"`

  - `"experimental-claude-tag-2026-10-21"`

  - `"admin-ip-allowlist-2026-10-22"`

  - `"ce-claude-code-managed-settings-2026-10-06"`

  - `"ce-connectors-2026-09-16"`

  - `"ce-project-tags-2026-10-09"`

  - `"efs-2026-10-01"`

  - `"google-managed-data-controls-2026-09-01"`

  - `"mcp-client-2026-11-21"`

  - `"platform-efs-attestation-2026-11-05"`

  - `"resumption-2026-10-08"`

  - `"thinking-display-titles-2026-12-01"`

  - `"user-profiles-billing-2026-10-01"`

#### Body parameters

- `issuer_url: string`

  The `iss` claim value to match against.

  minLength: 1

- `name: string`

  Slug identifier (lowercase, digits, hyphens). Unique within the organization; a duplicate name returns 409.

  minLength: 1, maxLength: 255

- `check_jti: optional boolean or null`

  Whether the jwt-bearer exchange enforces JTI single-use (replay protection) for tokens from this issuer. Defaults to true. Applies only to assertions carrying a `jti` claim; tokens without one are accepted without single-use enforcement.

- `jwks: optional BetaJWKSDiscovery or BetaJWKSExplicitURL or BetaJWKSInline`

  How signing keys are obtained. Defaults to OIDC discovery.

  - `BetaJWKSDiscovery object`

    JWKS via the issuer's OIDC discovery document.

    - `type: "discovery"`

    - `ca_cert_pem: optional string or null`

      Optional custom CA (PEM) for TLS verification of the JWKS fetch.

      maxLength: 8192

    - `discovery_base: optional string or null`

      Set when the discovery URL differs from `issuer_url`.

  - `BetaJWKSExplicitURL object`

    JWKS fetched from a fixed endpoint.

    - `type: "explicit_url"`

    - `url: string`

      JWKS endpoint.

      minLength: 1

    - `ca_cert_pem: optional string or null`

      Optional custom CA (PEM) for TLS verification of the JWKS fetch.

      maxLength: 8192

  - `BetaJWKSInline object`

    JWKS supplied directly; no network fetch.

    - `type: "inline"`

    - `keys: array of map[unknown]`

      Inline JWK objects.

      minItems: 1

- `max_jwt_lifetime_seconds: optional number or null`

  Maximum allowed iat→exp spread for assertions from this issuer (1-176400 seconds, i.e. up to 49h). Defaults to 3600 (1h). Assertions must carry both `iat` and `exp`; a missing `iat` is rejected.

  minimum: 1, maximum: 176400

#### Returns

- `BetaFederationIssuer object`

  Registered external OIDC identity provider.

  Records an external IdP the organization trusts for the RFC 7523
  jwt-bearer grant. The `issuer_url` must match the JWT `iss` claim exactly.

  - `type: "federation_issuer"`

    default: federation_issuer

  - `id: string`

    Tagged ID of the federation issuer.

  - `archived_at: string or null`

    If set, all rules referencing this issuer reject token exchange.

    format: date-time

  - `archived_by_actor_id: string or null`

    Tagged ID (`user_`/`svac_`) of the actor that archived this issuer.

  - `check_jti: boolean`

    Whether the jwt-bearer exchange enforces JTI single-use (replay protection) for tokens from this issuer. Applies only to assertions carrying a `jti` claim; tokens without one are accepted without single-use enforcement.

  - `created_at: string`

    When this issuer was created.

    format: date-time

  - `created_by_actor_id: string or null`

    Tagged ID (`user_`/`svac_`) of the actor that created this issuer.

  - `issuer_url: string`

    The `iss` claim value. Incoming JWTs must match exactly.

  - `jwks: BetaJWKSDiscovery or BetaJWKSExplicitURL or BetaJWKSInline`

    How signing keys are obtained for signature verification.

    - `BetaJWKSDiscovery object`

      JWKS via the issuer's OIDC discovery document.

      - `type: "discovery"`

      - `ca_cert_pem: optional string or null`

        Optional custom CA (PEM) for TLS verification of the JWKS fetch.

        maxLength: 8192

      - `discovery_base: optional string or null`

        Set when the discovery URL differs from `issuer_url`.

    - `BetaJWKSExplicitURL object`

      JWKS fetched from a fixed endpoint.

      - `type: "explicit_url"`

      - `url: string`

        JWKS endpoint.

        minLength: 1

      - `ca_cert_pem: optional string or null`

        Optional custom CA (PEM) for TLS verification of the JWKS fetch.

        maxLength: 8192

    - `BetaJWKSInline object`

      JWKS supplied directly; no network fetch.

      - `type: "inline"`

      - `keys: array of map[unknown]`

        Inline JWK objects.

        minItems: 1

  - `jwks_polling_disabled_at: string or null`

    If set, Anthropic's JWKS poller has paused polling for this issuer after repeated fetch failures. Re-enable by sending `jwks_polling_disabled: false` via the issuer update endpoint (POST) once the upstream JWKS endpoint is fixed. You may need a Console session for this if the issuer backs a rule with any scope other than `workspace:developer` or `workspace:inference`. See [Permissions and constraints](https://platform.claude.com/docs/en/manage-claude/wif-admin-api?sdk=http#permissions-and-constraints).

    format: date-time

  - `max_jwt_lifetime_seconds: number`

    Maximum allowed iat→exp spread for assertions from this issuer (1-176400 seconds, i.e. up to 49h). Assertions must carry both `iat` and `exp`; a missing `iat` is rejected.

  - `name: string`

    Admin-chosen slug identifier.

  - `poll_status: BetaFederationIssuerPollStatus or null`

    Live state of Anthropic's JWKS polling for this issuer. Populated on both single-issuer retrieval and list responses, including archived issuers. Typically null for inline-key issuers (no polling), or when poll status is temporarily unavailable or polling has not started yet.

    - `consecutive_failures: number`

      Consecutive fetch failures since the last success.

    - `last_fetched_at: string or null`

      When the last successful fetch completed.

      format: date-time

    - `next_poll_at: string or null`

      When the next fetch is scheduled. Null if paused.

      format: date-time

  - `updated_at: string`

    When this issuer was last updated.

    format: date-time

  - `updated_by_actor_id: string or null`

    Tagged ID (`user_`/`svac_`) of the actor that last updated this issuer.

#### Errors

Any method can also return the general [HTTP errors](https://platform.claude.com/docs/en/api/errors?sdk=http).

Each code below is the value of `error.details.error_code` in the response body.

- `sandbox_egress_restricted` (HTTP status 403)

  The request came from a Claude sandbox with restricted network access, which is not allowed to make this request. Send it from outside the sandbox, or from a sandbox with unrestricted network access.

#### Example

```bash
curl https://api.anthropic.com/v1/organizations/federation_issuers \
    -H 'Content-Type: application/json' \
    -H 'anthropic-version: 2026-10-21' \
    -H "Authorization: Bearer $ANTHROPIC_API_KEY" \
    -d '{
          "issuer_url": "https://token.actions.githubusercontent.com",
          "name": "github-actions"
        }'
```

##### Response (200)

```json
{
  "id": "fdis_01SDCCSbTxrXDpWc1phhtcfK",
  "archived_at": "2019-12-27T18:11:19.117Z",
  "archived_by_actor_id": "archived_by_actor_id",
  "check_jti": true,
  "created_at": "2024-10-30T23:58:27.427722Z",
  "created_by_actor_id": "created_by_actor_id",
  "issuer_url": "https://token.actions.githubusercontent.com",
  "jwks": {
    "type": "discovery",
    "ca_cert_pem": "ca_cert_pem",
    "discovery_base": "discovery_base"
  },
  "jwks_polling_disabled_at": "2019-12-27T18:11:19.117Z",
  "max_jwt_lifetime_seconds": 0,
  "name": "github-actions",
  "poll_status": {
    "consecutive_failures": 0,
    "last_fetched_at": "2019-12-27T18:11:19.117Z",
    "next_poll_at": "2019-12-27T18:11:19.117Z"
  },
  "type": "federation_issuer",
  "updated_at": "2024-10-30T23:58:27.427722Z",
  "updated_by_actor_id": "updated_by_actor_id"
}
```

### List Federation Issuers

**GET** `/v1/organizations/federation_issuers`

**Requires an OAuth access token with the `org:admin` scope**, from `ant auth login --scope org:admin` or a workload identity federation rule; Admin API keys are not accepted. See [Manage WIF with the Admin API](https://platform.claude.com/docs/en/manage-claude/wif-admin-api?sdk=http).

List federation issuers in your organization.

Archived issuers are excluded unless `include_archived=true`.

#### Query parameters

- `include_archived: optional boolean`

  Include archived resources. Defaults to false.

  default: false

- `limit: optional number`

  Number of results per page.

  default: 20, minimum: 1, maximum: 100

- `page: optional string`

  Opaque cursor from a previous response's `next_page`.

#### Headers

- `"anthropic-version": optional string`

  The version of the Claude API you want to use.

  Read more about versioning and our version history [here](https://platform.claude.com/docs/en/api/versioning?sdk=http).

- `"anthropic-beta": optional array of AnthropicBeta`

  Optional header to specify the beta version(s) you want to use.

  - `string`

  - `"computer-use-2024-10-22"`

  - `"computer-use-2025-01-24"`

  - `"output-128k-2025-02-19"`

  - `"mcp-client-2025-04-04"`

  - `"mcp-client-2025-11-20"`

  - `"dev-full-thinking-2025-05-14"`

  - `"interleaved-thinking-2025-05-14"`

  - `"code-execution-2025-05-22"`

  - `"context-1m-2025-08-07"`

  - `"context-management-2025-06-27"`

  - `"model-context-window-exceeded-2025-08-26"`

  - `"fast-mode-2026-02-01"`

  - `"output-300k-2026-03-24"`

  - `"user-profiles-2026-03-24"`

  - `"user-profiles-2026-08-18"`

  - `"user-profiles-2026-09-04"`

  - `"advisor-tool-2026-03-01"`

  - `"managed-agents-2026-04-01"`

  - `"dreaming-2026-04-21"`

  - `"thinking-token-count-2026-05-13"`

  - `"server-side-fallback-2026-06-01"`

  - `"server-side-fallback-2026-07-01"`

  - `"fallback-credit-2026-06-01"`

  - `"fallback-credit-2026-07-01"`

  - `"agent-memory-2026-07-22"`

  - `"mid-conversation-tool-changes-2026-07-01"`

  - `"compact-2026-01-12"`

  - `"computer-use-2025-11-24"`

  - `"mcp-tunnels-2026-06-22"`

  - `"structured-outputs-2025-11-13"`

  - `"task-budgets-2026-03-13"`

  - `"thinking-display-updates-2026-08-18"`

  - `"mid-conversation-output-config-2026-07-01"`

  - `"thinking-binding-controls-2026-08-01"`

  - `"mid-conversation-system-clear-at-2026-08-21"`

  - `"compact-2026-09-04"`

  - `"inline-tools-2026-09-15"`

  - `"mcp-client-2026-09-15"`

  - `"ce-plugins-2026-09-01"`

  - `"spend-limit-reads-2026-09-26"`

  - `"telemetry-destinations-2026-08-11"`

  - `"webhooks-2026-10-07"`

  - `"admin-user-sign-out-2026-10-08"`

  - `"message-threads-2026-08-12"`

  - `"analytics-usage-cost-2026-08-24"`

  - `"experimental-claude-tag-2026-10-21"`

  - `"admin-ip-allowlist-2026-10-22"`

  - `"ce-claude-code-managed-settings-2026-10-06"`

  - `"ce-connectors-2026-09-16"`

  - `"ce-project-tags-2026-10-09"`

  - `"efs-2026-10-01"`

  - `"google-managed-data-controls-2026-09-01"`

  - `"mcp-client-2026-11-21"`

  - `"platform-efs-attestation-2026-11-05"`

  - `"resumption-2026-10-08"`

  - `"thinking-display-titles-2026-12-01"`

  - `"user-profiles-billing-2026-10-01"`

#### Returns

- `data: array of BetaFederationIssuer`

  - `type: "federation_issuer"`

    default: federation_issuer

  - `id: string`

    Tagged ID of the federation issuer.

  - `archived_at: string or null`

    If set, all rules referencing this issuer reject token exchange.

    format: date-time

  - `archived_by_actor_id: string or null`

    Tagged ID (`user_`/`svac_`) of the actor that archived this issuer.

  - `check_jti: boolean`

    Whether the jwt-bearer exchange enforces JTI single-use (replay protection) for tokens from this issuer. Applies only to assertions carrying a `jti` claim; tokens without one are accepted without single-use enforcement.

  - `created_at: string`

    When this issuer was created.

    format: date-time

  - `created_by_actor_id: string or null`

    Tagged ID (`user_`/`svac_`) of the actor that created this issuer.

  - `issuer_url: string`

    The `iss` claim value. Incoming JWTs must match exactly.

  - `jwks: BetaJWKSDiscovery or BetaJWKSExplicitURL or BetaJWKSInline`

    How signing keys are obtained for signature verification.

    - `BetaJWKSDiscovery object`

      JWKS via the issuer's OIDC discovery document.

      - `type: "discovery"`

      - `ca_cert_pem: optional string or null`

        Optional custom CA (PEM) for TLS verification of the JWKS fetch.

        maxLength: 8192

      - `discovery_base: optional string or null`

        Set when the discovery URL differs from `issuer_url`.

    - `BetaJWKSExplicitURL object`

      JWKS fetched from a fixed endpoint.

      - `type: "explicit_url"`

      - `url: string`

        JWKS endpoint.

        minLength: 1

      - `ca_cert_pem: optional string or null`

        Optional custom CA (PEM) for TLS verification of the JWKS fetch.

        maxLength: 8192

    - `BetaJWKSInline object`

      JWKS supplied directly; no network fetch.

      - `type: "inline"`

      - `keys: array of map[unknown]`

        Inline JWK objects.

        minItems: 1

  - `jwks_polling_disabled_at: string or null`

    If set, Anthropic's JWKS poller has paused polling for this issuer after repeated fetch failures. Re-enable by sending `jwks_polling_disabled: false` via the issuer update endpoint (POST) once the upstream JWKS endpoint is fixed. You may need a Console session for this if the issuer backs a rule with any scope other than `workspace:developer` or `workspace:inference`. See [Permissions and constraints](https://platform.claude.com/docs/en/manage-claude/wif-admin-api?sdk=http#permissions-and-constraints).

    format: date-time

  - `max_jwt_lifetime_seconds: number`

    Maximum allowed iat→exp spread for assertions from this issuer (1-176400 seconds, i.e. up to 49h). Assertions must carry both `iat` and `exp`; a missing `iat` is rejected.

  - `name: string`

    Admin-chosen slug identifier.

  - `poll_status: BetaFederationIssuerPollStatus or null`

    Live state of Anthropic's JWKS polling for this issuer. Populated on both single-issuer retrieval and list responses, including archived issuers. Typically null for inline-key issuers (no polling), or when poll status is temporarily unavailable or polling has not started yet.

    - `consecutive_failures: number`

      Consecutive fetch failures since the last success.

    - `last_fetched_at: string or null`

      When the last successful fetch completed.

      format: date-time

    - `next_poll_at: string or null`

      When the next fetch is scheduled. Null if paused.

      format: date-time

  - `updated_at: string`

    When this issuer was last updated.

    format: date-time

  - `updated_by_actor_id: string or null`

    Tagged ID (`user_`/`svac_`) of the actor that last updated this issuer.

- `next_page: string or null`

  Opaque cursor for the next page, or null if no more results.

#### Example

```bash
curl https://api.anthropic.com/v1/organizations/federation_issuers \
    -H 'anthropic-version: 2026-10-21' \
    -H "Authorization: Bearer $ANTHROPIC_API_KEY"
```

##### Response (200)

```json
{
  "data": [
    {
      "id": "fdis_01SDCCSbTxrXDpWc1phhtcfK",
      "archived_at": "2019-12-27T18:11:19.117Z",
      "archived_by_actor_id": "archived_by_actor_id",
      "check_jti": true,
      "created_at": "2024-10-30T23:58:27.427722Z",
      "created_by_actor_id": "created_by_actor_id",
      "issuer_url": "https://token.actions.githubusercontent.com",
      "jwks": {
        "type": "discovery",
        "ca_cert_pem": "ca_cert_pem",
        "discovery_base": "discovery_base"
      },
      "jwks_polling_disabled_at": "2019-12-27T18:11:19.117Z",
      "max_jwt_lifetime_seconds": 0,
      "name": "github-actions",
      "poll_status": {
        "consecutive_failures": 0,
        "last_fetched_at": "2019-12-27T18:11:19.117Z",
        "next_poll_at": "2019-12-27T18:11:19.117Z"
      },
      "type": "federation_issuer",
      "updated_at": "2024-10-30T23:58:27.427722Z",
      "updated_by_actor_id": "updated_by_actor_id"
    }
  ],
  "next_page": "next_page"
}
```

### Get Federation Issuer

**GET** `/v1/organizations/federation_issuers/{federation_issuer_id}`

**Requires an OAuth access token with the `org:admin` scope**, from `ant auth login --scope org:admin` or a workload identity federation rule; Admin API keys are not accepted. See [Manage WIF with the Admin API](https://platform.claude.com/docs/en/manage-claude/wif-admin-api?sdk=http).

Retrieve a federation issuer by its ID (`fdis_...`).

#### Path parameters

- `federation_issuer_id: string`

  ID of the federation issuer.

#### Headers

- `"anthropic-version": optional string`

  The version of the Claude API you want to use.

  Read more about versioning and our version history [here](https://platform.claude.com/docs/en/api/versioning?sdk=http).

- `"anthropic-beta": optional array of AnthropicBeta`

  Optional header to specify the beta version(s) you want to use.

  - `string`

  - `"computer-use-2024-10-22"`

  - `"computer-use-2025-01-24"`

  - `"output-128k-2025-02-19"`

  - `"mcp-client-2025-04-04"`

  - `"mcp-client-2025-11-20"`

  - `"dev-full-thinking-2025-05-14"`

  - `"interleaved-thinking-2025-05-14"`

  - `"code-execution-2025-05-22"`

  - `"context-1m-2025-08-07"`

  - `"context-management-2025-06-27"`

  - `"model-context-window-exceeded-2025-08-26"`

  - `"fast-mode-2026-02-01"`

  - `"output-300k-2026-03-24"`

  - `"user-profiles-2026-03-24"`

  - `"user-profiles-2026-08-18"`

  - `"user-profiles-2026-09-04"`

  - `"advisor-tool-2026-03-01"`

  - `"managed-agents-2026-04-01"`

  - `"dreaming-2026-04-21"`

  - `"thinking-token-count-2026-05-13"`

  - `"server-side-fallback-2026-06-01"`

  - `"server-side-fallback-2026-07-01"`

  - `"fallback-credit-2026-06-01"`

  - `"fallback-credit-2026-07-01"`

  - `"agent-memory-2026-07-22"`

  - `"mid-conversation-tool-changes-2026-07-01"`

  - `"compact-2026-01-12"`

  - `"computer-use-2025-11-24"`

  - `"mcp-tunnels-2026-06-22"`

  - `"structured-outputs-2025-11-13"`

  - `"task-budgets-2026-03-13"`

  - `"thinking-display-updates-2026-08-18"`

  - `"mid-conversation-output-config-2026-07-01"`

  - `"thinking-binding-controls-2026-08-01"`

  - `"mid-conversation-system-clear-at-2026-08-21"`

  - `"compact-2026-09-04"`

  - `"inline-tools-2026-09-15"`

  - `"mcp-client-2026-09-15"`

  - `"ce-plugins-2026-09-01"`

  - `"spend-limit-reads-2026-09-26"`

  - `"telemetry-destinations-2026-08-11"`

  - `"webhooks-2026-10-07"`

  - `"admin-user-sign-out-2026-10-08"`

  - `"message-threads-2026-08-12"`

  - `"analytics-usage-cost-2026-08-24"`

  - `"experimental-claude-tag-2026-10-21"`

  - `"admin-ip-allowlist-2026-10-22"`

  - `"ce-claude-code-managed-settings-2026-10-06"`

  - `"ce-connectors-2026-09-16"`

  - `"ce-project-tags-2026-10-09"`

  - `"efs-2026-10-01"`

  - `"google-managed-data-controls-2026-09-01"`

  - `"mcp-client-2026-11-21"`

  - `"platform-efs-attestation-2026-11-05"`

  - `"resumption-2026-10-08"`

  - `"thinking-display-titles-2026-12-01"`

  - `"user-profiles-billing-2026-10-01"`

#### Returns

- `BetaFederationIssuer object`

  Registered external OIDC identity provider.

  Records an external IdP the organization trusts for the RFC 7523
  jwt-bearer grant. The `issuer_url` must match the JWT `iss` claim exactly.

  - `type: "federation_issuer"`

    default: federation_issuer

  - `id: string`

    Tagged ID of the federation issuer.

  - `archived_at: string or null`

    If set, all rules referencing this issuer reject token exchange.

    format: date-time

  - `archived_by_actor_id: string or null`

    Tagged ID (`user_`/`svac_`) of the actor that archived this issuer.

  - `check_jti: boolean`

    Whether the jwt-bearer exchange enforces JTI single-use (replay protection) for tokens from this issuer. Applies only to assertions carrying a `jti` claim; tokens without one are accepted without single-use enforcement.

  - `created_at: string`

    When this issuer was created.

    format: date-time

  - `created_by_actor_id: string or null`

    Tagged ID (`user_`/`svac_`) of the actor that created this issuer.

  - `issuer_url: string`

    The `iss` claim value. Incoming JWTs must match exactly.

  - `jwks: BetaJWKSDiscovery or BetaJWKSExplicitURL or BetaJWKSInline`

    How signing keys are obtained for signature verification.

    - `BetaJWKSDiscovery object`

      JWKS via the issuer's OIDC discovery document.

      - `type: "discovery"`

      - `ca_cert_pem: optional string or null`

        Optional custom CA (PEM) for TLS verification of the JWKS fetch.

        maxLength: 8192

      - `discovery_base: optional string or null`

        Set when the discovery URL differs from `issuer_url`.

    - `BetaJWKSExplicitURL object`

      JWKS fetched from a fixed endpoint.

      - `type: "explicit_url"`

      - `url: string`

        JWKS endpoint.

        minLength: 1

      - `ca_cert_pem: optional string or null`

        Optional custom CA (PEM) for TLS verification of the JWKS fetch.

        maxLength: 8192

    - `BetaJWKSInline object`

      JWKS supplied directly; no network fetch.

      - `type: "inline"`

      - `keys: array of map[unknown]`

        Inline JWK objects.

        minItems: 1

  - `jwks_polling_disabled_at: string or null`

    If set, Anthropic's JWKS poller has paused polling for this issuer after repeated fetch failures. Re-enable by sending `jwks_polling_disabled: false` via the issuer update endpoint (POST) once the upstream JWKS endpoint is fixed. You may need a Console session for this if the issuer backs a rule with any scope other than `workspace:developer` or `workspace:inference`. See [Permissions and constraints](https://platform.claude.com/docs/en/manage-claude/wif-admin-api?sdk=http#permissions-and-constraints).

    format: date-time

  - `max_jwt_lifetime_seconds: number`

    Maximum allowed iat→exp spread for assertions from this issuer (1-176400 seconds, i.e. up to 49h). Assertions must carry both `iat` and `exp`; a missing `iat` is rejected.

  - `name: string`

    Admin-chosen slug identifier.

  - `poll_status: BetaFederationIssuerPollStatus or null`

    Live state of Anthropic's JWKS polling for this issuer. Populated on both single-issuer retrieval and list responses, including archived issuers. Typically null for inline-key issuers (no polling), or when poll status is temporarily unavailable or polling has not started yet.

    - `consecutive_failures: number`

      Consecutive fetch failures since the last success.

    - `last_fetched_at: string or null`

      When the last successful fetch completed.

      format: date-time

    - `next_poll_at: string or null`

      When the next fetch is scheduled. Null if paused.

      format: date-time

  - `updated_at: string`

    When this issuer was last updated.

    format: date-time

  - `updated_by_actor_id: string or null`

    Tagged ID (`user_`/`svac_`) of the actor that last updated this issuer.

#### Example

```bash
curl https://api.anthropic.com/v1/organizations/federation_issuers/$FEDERATION_ISSUER_ID \
    -H 'anthropic-version: 2026-10-21' \
    -H "Authorization: Bearer $ANTHROPIC_API_KEY"
```

##### Response (200)

```json
{
  "id": "fdis_01SDCCSbTxrXDpWc1phhtcfK",
  "archived_at": "2019-12-27T18:11:19.117Z",
  "archived_by_actor_id": "archived_by_actor_id",
  "check_jti": true,
  "created_at": "2024-10-30T23:58:27.427722Z",
  "created_by_actor_id": "created_by_actor_id",
  "issuer_url": "https://token.actions.githubusercontent.com",
  "jwks": {
    "type": "discovery",
    "ca_cert_pem": "ca_cert_pem",
    "discovery_base": "discovery_base"
  },
  "jwks_polling_disabled_at": "2019-12-27T18:11:19.117Z",
  "max_jwt_lifetime_seconds": 0,
  "name": "github-actions",
  "poll_status": {
    "consecutive_failures": 0,
    "last_fetched_at": "2019-12-27T18:11:19.117Z",
    "next_poll_at": "2019-12-27T18:11:19.117Z"
  },
  "type": "federation_issuer",
  "updated_at": "2024-10-30T23:58:27.427722Z",
  "updated_by_actor_id": "updated_by_actor_id"
}
```

### Update Federation Issuer

**POST** `/v1/organizations/federation_issuers/{federation_issuer_id}`

**Requires an OAuth access token with the `org:admin` scope**, from `ant auth login --scope org:admin` or a workload identity federation rule; Admin API keys are not accepted. See [Manage WIF with the Admin API](https://platform.claude.com/docs/en/manage-claude/wif-admin-api?sdk=http).

Partially update a federation issuer.

Setting `jwks` replaces the full JWKS shape at once. Archived issuers
cannot be updated; this returns 400. Create a new issuer instead.

To update an issuer that backs a rule with a scope other than
`workspace:developer` or `workspace:inference`, you may need a Console
session. See [Permissions and
constraints](https://platform.claude.com/docs/en/manage-claude/wif-admin-api?sdk=http#permissions-and-constraints).

#### Path parameters

- `federation_issuer_id: string`

  ID of the federation issuer to update.

#### Headers

- `"anthropic-version": optional string`

  The version of the Claude API you want to use.

  Read more about versioning and our version history [here](https://platform.claude.com/docs/en/api/versioning?sdk=http).

- `"anthropic-beta": optional array of AnthropicBeta`

  Optional header to specify the beta version(s) you want to use.

  - `string`

  - `"computer-use-2024-10-22"`

  - `"computer-use-2025-01-24"`

  - `"output-128k-2025-02-19"`

  - `"mcp-client-2025-04-04"`

  - `"mcp-client-2025-11-20"`

  - `"dev-full-thinking-2025-05-14"`

  - `"interleaved-thinking-2025-05-14"`

  - `"code-execution-2025-05-22"`

  - `"context-1m-2025-08-07"`

  - `"context-management-2025-06-27"`

  - `"model-context-window-exceeded-2025-08-26"`

  - `"fast-mode-2026-02-01"`

  - `"output-300k-2026-03-24"`

  - `"user-profiles-2026-03-24"`

  - `"user-profiles-2026-08-18"`

  - `"user-profiles-2026-09-04"`

  - `"advisor-tool-2026-03-01"`

  - `"managed-agents-2026-04-01"`

  - `"dreaming-2026-04-21"`

  - `"thinking-token-count-2026-05-13"`

  - `"server-side-fallback-2026-06-01"`

  - `"server-side-fallback-2026-07-01"`

  - `"fallback-credit-2026-06-01"`

  - `"fallback-credit-2026-07-01"`

  - `"agent-memory-2026-07-22"`

  - `"mid-conversation-tool-changes-2026-07-01"`

  - `"compact-2026-01-12"`

  - `"computer-use-2025-11-24"`

  - `"mcp-tunnels-2026-06-22"`

  - `"structured-outputs-2025-11-13"`

  - `"task-budgets-2026-03-13"`

  - `"thinking-display-updates-2026-08-18"`

  - `"mid-conversation-output-config-2026-07-01"`

  - `"thinking-binding-controls-2026-08-01"`

  - `"mid-conversation-system-clear-at-2026-08-21"`

  - `"compact-2026-09-04"`

  - `"inline-tools-2026-09-15"`

  - `"mcp-client-2026-09-15"`

  - `"ce-plugins-2026-09-01"`

  - `"spend-limit-reads-2026-09-26"`

  - `"telemetry-destinations-2026-08-11"`

  - `"webhooks-2026-10-07"`

  - `"admin-user-sign-out-2026-10-08"`

  - `"message-threads-2026-08-12"`

  - `"analytics-usage-cost-2026-08-24"`

  - `"experimental-claude-tag-2026-10-21"`

  - `"admin-ip-allowlist-2026-10-22"`

  - `"ce-claude-code-managed-settings-2026-10-06"`

  - `"ce-connectors-2026-09-16"`

  - `"ce-project-tags-2026-10-09"`

  - `"efs-2026-10-01"`

  - `"google-managed-data-controls-2026-09-01"`

  - `"mcp-client-2026-11-21"`

  - `"platform-efs-attestation-2026-11-05"`

  - `"resumption-2026-10-08"`

  - `"thinking-display-titles-2026-12-01"`

  - `"user-profiles-billing-2026-10-01"`

#### Body parameters

- `check_jti: optional boolean or null`

  Whether the jwt-bearer exchange enforces JTI single-use (replay protection) for tokens from this issuer. Applies only to assertions carrying a `jti` claim; tokens without one are accepted without single-use enforcement.

- `issuer_url: optional string or null`

  Replaces the `iss` claim value to match against. For discovery-mode issuers without a `discovery_base`, this is also the URL Anthropic fetches the OIDC discovery document and signing keys from, so changing it repoints the JWKS source. Changing the issuer URL to a well-known shared platform is rejected while any live rule under this issuer would not constrain tenant identity.

  minLength: 1

- `jwks: optional BetaJWKSDiscovery or BetaJWKSExplicitURL or BetaJWKSInline or null`

  Replaces the entire JWKS configuration.

  - `BetaJWKSDiscovery object`

    JWKS via the issuer's OIDC discovery document.

    - `type: "discovery"`

    - `ca_cert_pem: optional string or null`

      Optional custom CA (PEM) for TLS verification of the JWKS fetch.

      maxLength: 8192

    - `discovery_base: optional string or null`

      Set when the discovery URL differs from `issuer_url`.

  - `BetaJWKSExplicitURL object`

    JWKS fetched from a fixed endpoint.

    - `type: "explicit_url"`

    - `url: string`

      JWKS endpoint.

      minLength: 1

    - `ca_cert_pem: optional string or null`

      Optional custom CA (PEM) for TLS verification of the JWKS fetch.

      maxLength: 8192

  - `BetaJWKSInline object`

    JWKS supplied directly; no network fetch.

    - `type: "inline"`

    - `keys: array of map[unknown]`

      Inline JWK objects.

      minItems: 1

- `jwks_polling_disabled: optional boolean or null`

  Only `false` is accepted, to re-enable polling after the system pauses it. Polling is paused automatically; sending `true` is rejected.

- `max_jwt_lifetime_seconds: optional number or null`

  Maximum allowed iat→exp spread for assertions from this issuer (1-176400 seconds, i.e. up to 49h). Assertions must carry both `iat` and `exp`; a missing `iat` is rejected.

  minimum: 1, maximum: 176400

- `name: optional string or null`

  Replaces the slug identifier (lowercase, digits, hyphens). Unique within the organization; a duplicate name returns 409.

  minLength: 1, maxLength: 255

#### Returns

- `BetaFederationIssuer object`

  Registered external OIDC identity provider.

  Records an external IdP the organization trusts for the RFC 7523
  jwt-bearer grant. The `issuer_url` must match the JWT `iss` claim exactly.

  - `type: "federation_issuer"`

    default: federation_issuer

  - `id: string`

    Tagged ID of the federation issuer.

  - `archived_at: string or null`

    If set, all rules referencing this issuer reject token exchange.

    format: date-time

  - `archived_by_actor_id: string or null`

    Tagged ID (`user_`/`svac_`) of the actor that archived this issuer.

  - `check_jti: boolean`

    Whether the jwt-bearer exchange enforces JTI single-use (replay protection) for tokens from this issuer. Applies only to assertions carrying a `jti` claim; tokens without one are accepted without single-use enforcement.

  - `created_at: string`

    When this issuer was created.

    format: date-time

  - `created_by_actor_id: string or null`

    Tagged ID (`user_`/`svac_`) of the actor that created this issuer.

  - `issuer_url: string`

    The `iss` claim value. Incoming JWTs must match exactly.

  - `jwks: BetaJWKSDiscovery or BetaJWKSExplicitURL or BetaJWKSInline`

    How signing keys are obtained for signature verification.

    - `BetaJWKSDiscovery object`

      JWKS via the issuer's OIDC discovery document.

      - `type: "discovery"`

      - `ca_cert_pem: optional string or null`

        Optional custom CA (PEM) for TLS verification of the JWKS fetch.

        maxLength: 8192

      - `discovery_base: optional string or null`

        Set when the discovery URL differs from `issuer_url`.

    - `BetaJWKSExplicitURL object`

      JWKS fetched from a fixed endpoint.

      - `type: "explicit_url"`

      - `url: string`

        JWKS endpoint.

        minLength: 1

      - `ca_cert_pem: optional string or null`

        Optional custom CA (PEM) for TLS verification of the JWKS fetch.

        maxLength: 8192

    - `BetaJWKSInline object`

      JWKS supplied directly; no network fetch.

      - `type: "inline"`

      - `keys: array of map[unknown]`

        Inline JWK objects.

        minItems: 1

  - `jwks_polling_disabled_at: string or null`

    If set, Anthropic's JWKS poller has paused polling for this issuer after repeated fetch failures. Re-enable by sending `jwks_polling_disabled: false` via the issuer update endpoint (POST) once the upstream JWKS endpoint is fixed. You may need a Console session for this if the issuer backs a rule with any scope other than `workspace:developer` or `workspace:inference`. See [Permissions and constraints](https://platform.claude.com/docs/en/manage-claude/wif-admin-api?sdk=http#permissions-and-constraints).

    format: date-time

  - `max_jwt_lifetime_seconds: number`

    Maximum allowed iat→exp spread for assertions from this issuer (1-176400 seconds, i.e. up to 49h). Assertions must carry both `iat` and `exp`; a missing `iat` is rejected.

  - `name: string`

    Admin-chosen slug identifier.

  - `poll_status: BetaFederationIssuerPollStatus or null`

    Live state of Anthropic's JWKS polling for this issuer. Populated on both single-issuer retrieval and list responses, including archived issuers. Typically null for inline-key issuers (no polling), or when poll status is temporarily unavailable or polling has not started yet.

    - `consecutive_failures: number`

      Consecutive fetch failures since the last success.

    - `last_fetched_at: string or null`

      When the last successful fetch completed.

      format: date-time

    - `next_poll_at: string or null`

      When the next fetch is scheduled. Null if paused.

      format: date-time

  - `updated_at: string`

    When this issuer was last updated.

    format: date-time

  - `updated_by_actor_id: string or null`

    Tagged ID (`user_`/`svac_`) of the actor that last updated this issuer.

#### Errors

Any method can also return the general [HTTP errors](https://platform.claude.com/docs/en/api/errors?sdk=http).

Each code below is the value of `error.details.error_code` in the response body.

- `sandbox_egress_restricted` (HTTP status 403)

  The request came from a Claude sandbox with restricted network access, which is not allowed to make this request. Send it from outside the sandbox, or from a sandbox with unrestricted network access.

#### Example

```bash
curl https://api.anthropic.com/v1/organizations/federation_issuers/$FEDERATION_ISSUER_ID \
    -H 'Content-Type: application/json' \
    -H 'anthropic-version: 2026-10-21' \
    -H "Authorization: Bearer $ANTHROPIC_API_KEY" \
    -d '{}'
```

##### Response (200)

```json
{
  "id": "fdis_01SDCCSbTxrXDpWc1phhtcfK",
  "archived_at": "2019-12-27T18:11:19.117Z",
  "archived_by_actor_id": "archived_by_actor_id",
  "check_jti": true,
  "created_at": "2024-10-30T23:58:27.427722Z",
  "created_by_actor_id": "created_by_actor_id",
  "issuer_url": "https://token.actions.githubusercontent.com",
  "jwks": {
    "type": "discovery",
    "ca_cert_pem": "ca_cert_pem",
    "discovery_base": "discovery_base"
  },
  "jwks_polling_disabled_at": "2019-12-27T18:11:19.117Z",
  "max_jwt_lifetime_seconds": 0,
  "name": "github-actions",
  "poll_status": {
    "consecutive_failures": 0,
    "last_fetched_at": "2019-12-27T18:11:19.117Z",
    "next_poll_at": "2019-12-27T18:11:19.117Z"
  },
  "type": "federation_issuer",
  "updated_at": "2024-10-30T23:58:27.427722Z",
  "updated_by_actor_id": "updated_by_actor_id"
}
```

### Archive Federation Issuer

**POST** `/v1/organizations/federation_issuers/{federation_issuer_id}/archive`

**Requires an OAuth access token with the `org:admin` scope**, from `ant auth login --scope org:admin` or a workload identity federation rule; Admin API keys are not accepted. See [Manage WIF with the Admin API](https://platform.claude.com/docs/en/manage-claude/wif-admin-api?sdk=http).

Archive a federation issuer.

Idempotent; re-archiving returns the issuer with its original
`archived_at`. Rejected with 400 if any live (non-archived) federation
rule still references the issuer; archive those rules first (a rule's
issuer cannot be changed), or recreate them against another issuer.

#### Path parameters

- `federation_issuer_id: string`

  ID of the federation issuer to archive.

#### Headers

- `"anthropic-version": optional string`

  The version of the Claude API you want to use.

  Read more about versioning and our version history [here](https://platform.claude.com/docs/en/api/versioning?sdk=http).

- `"anthropic-beta": optional array of AnthropicBeta`

  Optional header to specify the beta version(s) you want to use.

  - `string`

  - `"computer-use-2024-10-22"`

  - `"computer-use-2025-01-24"`

  - `"output-128k-2025-02-19"`

  - `"mcp-client-2025-04-04"`

  - `"mcp-client-2025-11-20"`

  - `"dev-full-thinking-2025-05-14"`

  - `"interleaved-thinking-2025-05-14"`

  - `"code-execution-2025-05-22"`

  - `"context-1m-2025-08-07"`

  - `"context-management-2025-06-27"`

  - `"model-context-window-exceeded-2025-08-26"`

  - `"fast-mode-2026-02-01"`

  - `"output-300k-2026-03-24"`

  - `"user-profiles-2026-03-24"`

  - `"user-profiles-2026-08-18"`

  - `"user-profiles-2026-09-04"`

  - `"advisor-tool-2026-03-01"`

  - `"managed-agents-2026-04-01"`

  - `"dreaming-2026-04-21"`

  - `"thinking-token-count-2026-05-13"`

  - `"server-side-fallback-2026-06-01"`

  - `"server-side-fallback-2026-07-01"`

  - `"fallback-credit-2026-06-01"`

  - `"fallback-credit-2026-07-01"`

  - `"agent-memory-2026-07-22"`

  - `"mid-conversation-tool-changes-2026-07-01"`

  - `"compact-2026-01-12"`

  - `"computer-use-2025-11-24"`

  - `"mcp-tunnels-2026-06-22"`

  - `"structured-outputs-2025-11-13"`

  - `"task-budgets-2026-03-13"`

  - `"thinking-display-updates-2026-08-18"`

  - `"mid-conversation-output-config-2026-07-01"`

  - `"thinking-binding-controls-2026-08-01"`

  - `"mid-conversation-system-clear-at-2026-08-21"`

  - `"compact-2026-09-04"`

  - `"inline-tools-2026-09-15"`

  - `"mcp-client-2026-09-15"`

  - `"ce-plugins-2026-09-01"`

  - `"spend-limit-reads-2026-09-26"`

  - `"telemetry-destinations-2026-08-11"`

  - `"webhooks-2026-10-07"`

  - `"admin-user-sign-out-2026-10-08"`

  - `"message-threads-2026-08-12"`

  - `"analytics-usage-cost-2026-08-24"`

  - `"experimental-claude-tag-2026-10-21"`

  - `"admin-ip-allowlist-2026-10-22"`

  - `"ce-claude-code-managed-settings-2026-10-06"`

  - `"ce-connectors-2026-09-16"`

  - `"ce-project-tags-2026-10-09"`

  - `"efs-2026-10-01"`

  - `"google-managed-data-controls-2026-09-01"`

  - `"mcp-client-2026-11-21"`

  - `"platform-efs-attestation-2026-11-05"`

  - `"resumption-2026-10-08"`

  - `"thinking-display-titles-2026-12-01"`

  - `"user-profiles-billing-2026-10-01"`

#### Returns

- `BetaFederationIssuer object`

  Registered external OIDC identity provider.

  Records an external IdP the organization trusts for the RFC 7523
  jwt-bearer grant. The `issuer_url` must match the JWT `iss` claim exactly.

  - `type: "federation_issuer"`

    default: federation_issuer

  - `id: string`

    Tagged ID of the federation issuer.

  - `archived_at: string or null`

    If set, all rules referencing this issuer reject token exchange.

    format: date-time

  - `archived_by_actor_id: string or null`

    Tagged ID (`user_`/`svac_`) of the actor that archived this issuer.

  - `check_jti: boolean`

    Whether the jwt-bearer exchange enforces JTI single-use (replay protection) for tokens from this issuer. Applies only to assertions carrying a `jti` claim; tokens without one are accepted without single-use enforcement.

  - `created_at: string`

    When this issuer was created.

    format: date-time

  - `created_by_actor_id: string or null`

    Tagged ID (`user_`/`svac_`) of the actor that created this issuer.

  - `issuer_url: string`

    The `iss` claim value. Incoming JWTs must match exactly.

  - `jwks: BetaJWKSDiscovery or BetaJWKSExplicitURL or BetaJWKSInline`

    How signing keys are obtained for signature verification.

    - `BetaJWKSDiscovery object`

      JWKS via the issuer's OIDC discovery document.

      - `type: "discovery"`

      - `ca_cert_pem: optional string or null`

        Optional custom CA (PEM) for TLS verification of the JWKS fetch.

        maxLength: 8192

      - `discovery_base: optional string or null`

        Set when the discovery URL differs from `issuer_url`.

    - `BetaJWKSExplicitURL object`

      JWKS fetched from a fixed endpoint.

      - `type: "explicit_url"`

      - `url: string`

        JWKS endpoint.

        minLength: 1

      - `ca_cert_pem: optional string or null`

        Optional custom CA (PEM) for TLS verification of the JWKS fetch.

        maxLength: 8192

    - `BetaJWKSInline object`

      JWKS supplied directly; no network fetch.

      - `type: "inline"`

      - `keys: array of map[unknown]`

        Inline JWK objects.

        minItems: 1

  - `jwks_polling_disabled_at: string or null`

    If set, Anthropic's JWKS poller has paused polling for this issuer after repeated fetch failures. Re-enable by sending `jwks_polling_disabled: false` via the issuer update endpoint (POST) once the upstream JWKS endpoint is fixed. You may need a Console session for this if the issuer backs a rule with any scope other than `workspace:developer` or `workspace:inference`. See [Permissions and constraints](https://platform.claude.com/docs/en/manage-claude/wif-admin-api?sdk=http#permissions-and-constraints).

    format: date-time

  - `max_jwt_lifetime_seconds: number`

    Maximum allowed iat→exp spread for assertions from this issuer (1-176400 seconds, i.e. up to 49h). Assertions must carry both `iat` and `exp`; a missing `iat` is rejected.

  - `name: string`

    Admin-chosen slug identifier.

  - `poll_status: BetaFederationIssuerPollStatus or null`

    Live state of Anthropic's JWKS polling for this issuer. Populated on both single-issuer retrieval and list responses, including archived issuers. Typically null for inline-key issuers (no polling), or when poll status is temporarily unavailable or polling has not started yet.

    - `consecutive_failures: number`

      Consecutive fetch failures since the last success.

    - `last_fetched_at: string or null`

      When the last successful fetch completed.

      format: date-time

    - `next_poll_at: string or null`

      When the next fetch is scheduled. Null if paused.

      format: date-time

  - `updated_at: string`

    When this issuer was last updated.

    format: date-time

  - `updated_by_actor_id: string or null`

    Tagged ID (`user_`/`svac_`) of the actor that last updated this issuer.

#### Errors

Any method can also return the general [HTTP errors](https://platform.claude.com/docs/en/api/errors?sdk=http).

Each code below is the value of `error.details.error_code` in the response body.

- `sandbox_egress_restricted` (HTTP status 403)

  The request came from a Claude sandbox with restricted network access, which is not allowed to make this request. Send it from outside the sandbox, or from a sandbox with unrestricted network access.

#### Example

```bash
curl https://api.anthropic.com/v1/organizations/federation_issuers/$FEDERATION_ISSUER_ID/archive \
    -X POST \
    -H 'Content-Length: 0' \
    -H 'anthropic-version: 2026-10-21' \
    -H "Authorization: Bearer $ANTHROPIC_API_KEY"
```

##### Response (200)

```json
{
  "id": "fdis_01SDCCSbTxrXDpWc1phhtcfK",
  "archived_at": "2019-12-27T18:11:19.117Z",
  "archived_by_actor_id": "archived_by_actor_id",
  "check_jti": true,
  "created_at": "2024-10-30T23:58:27.427722Z",
  "created_by_actor_id": "created_by_actor_id",
  "issuer_url": "https://token.actions.githubusercontent.com",
  "jwks": {
    "type": "discovery",
    "ca_cert_pem": "ca_cert_pem",
    "discovery_base": "discovery_base"
  },
  "jwks_polling_disabled_at": "2019-12-27T18:11:19.117Z",
  "max_jwt_lifetime_seconds": 0,
  "name": "github-actions",
  "poll_status": {
    "consecutive_failures": 0,
    "last_fetched_at": "2019-12-27T18:11:19.117Z",
    "next_poll_at": "2019-12-27T18:11:19.117Z"
  },
  "type": "federation_issuer",
  "updated_at": "2024-10-30T23:58:27.427722Z",
  "updated_by_actor_id": "updated_by_actor_id"
}
```

## Federation › Rules

### Create Federation Rule

**POST** `/v1/organizations/federation_rules`

**Requires an OAuth access token with the `org:admin` scope**, from `ant auth login --scope org:admin` or a workload identity federation rule; Admin API keys are not accepted. See [Manage WIF with the Admin API](https://platform.claude.com/docs/en/manage-claude/wif-admin-api?sdk=http).

Create a federation rule owned by your organization.

The referenced issuer and the target service account must already exist
in the same organization; invalid references are rejected with a 400
error. The workspace reference is validated. Membership is not checked
at rule creation: token exchange resolves a single enabled workspace per
call and is rejected unless the target service account is a member of
that workspace (it is implicitly a member of the default workspace).
Rules on well-known shared issuers (GitHub Actions, GitLab, Buildkite,
Terraform Cloud, Google) must constrain tenant identity via an
identity-bearing claim, a tenant-pinning subject prefix (such as
`repo:YOUR_ORG/...`), or a CEL condition referencing one of those
identity claims (e.g. `claims.repository_owner`). With an OAuth token, you can
manage rules whose `oauth_scope` is `workspace:developer` or
`workspace:inference`. For other scopes, you may need a Console session. See
[Permissions and
constraints](https://platform.claude.com/docs/en/manage-claude/wif-admin-api?sdk=http#permissions-and-constraints).

#### Headers

- `"anthropic-version": optional string`

  The version of the Claude API you want to use.

  Read more about versioning and our version history [here](https://platform.claude.com/docs/en/api/versioning?sdk=http).

- `"anthropic-beta": optional array of AnthropicBeta`

  Optional header to specify the beta version(s) you want to use.

  - `string`

  - `"computer-use-2024-10-22"`

  - `"computer-use-2025-01-24"`

  - `"output-128k-2025-02-19"`

  - `"mcp-client-2025-04-04"`

  - `"mcp-client-2025-11-20"`

  - `"dev-full-thinking-2025-05-14"`

  - `"interleaved-thinking-2025-05-14"`

  - `"code-execution-2025-05-22"`

  - `"context-1m-2025-08-07"`

  - `"context-management-2025-06-27"`

  - `"model-context-window-exceeded-2025-08-26"`

  - `"fast-mode-2026-02-01"`

  - `"output-300k-2026-03-24"`

  - `"user-profiles-2026-03-24"`

  - `"user-profiles-2026-08-18"`

  - `"user-profiles-2026-09-04"`

  - `"advisor-tool-2026-03-01"`

  - `"managed-agents-2026-04-01"`

  - `"dreaming-2026-04-21"`

  - `"thinking-token-count-2026-05-13"`

  - `"server-side-fallback-2026-06-01"`

  - `"server-side-fallback-2026-07-01"`

  - `"fallback-credit-2026-06-01"`

  - `"fallback-credit-2026-07-01"`

  - `"agent-memory-2026-07-22"`

  - `"mid-conversation-tool-changes-2026-07-01"`

  - `"compact-2026-01-12"`

  - `"computer-use-2025-11-24"`

  - `"mcp-tunnels-2026-06-22"`

  - `"structured-outputs-2025-11-13"`

  - `"task-budgets-2026-03-13"`

  - `"thinking-display-updates-2026-08-18"`

  - `"mid-conversation-output-config-2026-07-01"`

  - `"thinking-binding-controls-2026-08-01"`

  - `"mid-conversation-system-clear-at-2026-08-21"`

  - `"compact-2026-09-04"`

  - `"inline-tools-2026-09-15"`

  - `"mcp-client-2026-09-15"`

  - `"ce-plugins-2026-09-01"`

  - `"spend-limit-reads-2026-09-26"`

  - `"telemetry-destinations-2026-08-11"`

  - `"webhooks-2026-10-07"`

  - `"admin-user-sign-out-2026-10-08"`

  - `"message-threads-2026-08-12"`

  - `"analytics-usage-cost-2026-08-24"`

  - `"experimental-claude-tag-2026-10-21"`

  - `"admin-ip-allowlist-2026-10-22"`

  - `"ce-claude-code-managed-settings-2026-10-06"`

  - `"ce-connectors-2026-09-16"`

  - `"ce-project-tags-2026-10-09"`

  - `"efs-2026-10-01"`

  - `"google-managed-data-controls-2026-09-01"`

  - `"mcp-client-2026-11-21"`

  - `"platform-efs-attestation-2026-11-05"`

  - `"resumption-2026-10-08"`

  - `"thinking-display-titles-2026-12-01"`

  - `"user-profiles-billing-2026-10-01"`

#### Body parameters

- `issuer_id: string`

  Tagged ID of the federation issuer.

- `match: BetaFederationRuleMatch`

  Conditions the verified JWT must satisfy for this rule to apply. At least one of `subject_prefix` (other than a wildcard-only value like `*`), `claims`, or `condition` is required; `audience` alone is not sufficient, and neither is an `iss` entry in `claims` that equals the issuer's own `issuer_url`.

  - `audience: optional string or null`

    Exact match against the `aud` claim (any element if array). When omitted, the JWT's `aud` must still equal Anthropic's expected audience for the issuer; setting this field overrides that default.

    maxLength: 1024

  - `claims: optional map[string] or null`

    Exact-match `{claim: value}` pairs against top-level claims. Only string-valued claims can be matched; use `condition` for non-string claims.

  - `condition: optional string or null`

    CEL expression over claims for logic the structural fields can't express. Must evaluate to a boolean and may reference only the `claims` variable; a constant-true expression (such as `true`) is rejected with 400.

    maxLength: 4096

  - `subject_prefix: optional string or null`

    Match the verified JWT `sub` claim. Exact match unless the value ends with `*`, in which case it is a prefix match. Example: `repo:my-org/my-repo:ref:refs/heads/main`.

    maxLength: 1024

- `name: string`

  Slug identifier (lowercase, digits, hyphens). Unique within the organization; a duplicate name returns 409.

  minLength: 1, maxLength: 255

- `oauth_scope: string`

  Space-separated OAuth scopes. With an OAuth token, you can set `workspace:developer` or `workspace:inference`. To set other scopes, such as `org:admin`, you may need a Console session. See [Permissions and constraints](https://platform.claude.com/docs/en/manage-claude/wif-admin-api?sdk=http#permissions-and-constraints).

  minLength: 1

- `target: BetaServiceAccountTarget`

  Identity that tokens minted via this rule act as. Currently always a `service_account` target.

  - `type: "service_account"`

  - `service_account_id: string`

    Tagged ID of the service account to mint tokens for.

  - `service_account_name: optional string or null`

    Service account's display name at read time. Ignored on writes.

- `applies_to_all_workspaces: optional boolean`

  When true, enable this rule for every workspace in the org (including workspaces created later).

- `attributes: optional map[string] or null`

  CEL expressions `{name: expr}` extracting named values from claims. Not yet supported; any non-empty value is rejected with 400.

- `description: optional string or null`

  Optional free-text description.

  maxLength: 2000

- `token_lifetime_seconds: optional number`

  Lifetime in seconds for access tokens minted via this rule (60-86400). Defaults to 3600 (1h). Minted tokens are capped at `max(60, min(this value, 2 × remaining assertion validity))` seconds.

  minimum: 60, maximum: 86400

- `workspace_id: optional string or null`

  Tagged ID of the workspace to enable this rule for. Required unless `applies_to_all_workspaces` is true. Additional workspaces can be added via the `/federation_rules/{federation_rule_id}/workspaces` sub-resource.

#### Returns

- `BetaFederationRule object`

  Authorization rule binding an external OIDC identity to Anthropic.

  Evaluates the match conditions and mints an OAuth access token for the
  resolved target, scoped to a single workspace where the rule is enabled
  (chosen by the caller at exchange time when the rule is enabled for more
  than one). For rules enabled via `workspace_ids` or
  `applies_to_all_workspaces`, the target service account must be a member
  of that workspace (it is implicitly a member of the default workspace);
  rules carrying only the legacy `workspace_id` binding do not enforce
  this.

  - `type: "federation_rule"`

    default: federation_rule

  - `id: string`

    Tagged ID of the federation rule.

  - `applies_to_all_workspaces: boolean`

    When true, this rule is enabled for every workspace in the org (including ones created after the rule). `workspace_ids` is ignored at exchange time.

  - `archived_at: string or null`

    If set, this rule is archived and rejects token exchange.

    format: date-time

  - `archived_by_actor_id: string or null`

    Tagged ID (`user_`/`svac_`) of the actor that archived this rule.

  - `attributes: map[string] or null`

    CEL expressions extracting named values from claims. Not yet supported; always null.

  - `created_at: string`

    When this rule was created.

    format: date-time

  - `created_by_actor_id: string or null`

    Tagged ID (`user_`/`svac_`) of the actor that created this rule.

  - `description: string or null`

    Optional free-text description.

  - `issuer_id: string`

    Tagged ID of the issuer whose tokens this rule accepts.

  - `issuer_name: string or null`

    Issuer's display name at read time.

  - `match: BetaFederationRuleMatch`

    Conditions the verified JWT must satisfy for this rule to apply. All populated matcher fields must pass.

    - `audience: optional string or null`

      Exact match against the `aud` claim (any element if array). When omitted, the JWT's `aud` must still equal Anthropic's expected audience for the issuer; setting this field overrides that default.

      maxLength: 1024

    - `claims: optional map[string] or null`

      Exact-match `{claim: value}` pairs against top-level claims. Only string-valued claims can be matched; use `condition` for non-string claims.

    - `condition: optional string or null`

      CEL expression over claims for logic the structural fields can't express. Must evaluate to a boolean and may reference only the `claims` variable; a constant-true expression (such as `true`) is rejected with 400.

      maxLength: 4096

    - `subject_prefix: optional string or null`

      Match the verified JWT `sub` claim. Exact match unless the value ends with `*`, in which case it is a prefix match. Example: `repo:my-org/my-repo:ref:refs/heads/main`.

      maxLength: 1024

  - `name: string`

    Admin-chosen slug identifier.

  - `oauth_scope: string`

    Space-separated OAuth scopes granted on the minted token.

  - `target: BetaServiceAccountTarget`

    What this rule targets. Check `type` before reading the other fields. Tokens minted via a rule whose target `type` is `service_account` act as that service account.

    - `type: "service_account"`

    - `service_account_id: string`

      Tagged ID of the service account to mint tokens for.

    - `service_account_name: optional string or null`

      Service account's display name at read time. Ignored on writes.

  - `token_lifetime_seconds: number`

    Lifetime in seconds of access tokens minted via this rule. Minted tokens are capped at `max(60, min(this value, 2 × remaining assertion validity))` seconds.

  - `updated_at: string`

    When this rule was last updated.

    format: date-time

  - `updated_by_actor_id: string or null`

    Tagged ID (`user_`/`svac_`) of the actor that last updated this rule.

  - `workspace_id: string or null`

    Legacy single-workspace binding. Prefer `workspace_ids` and the `/federation_rules/{federation_rule_id}/workspaces` sub-resource for managing workspace enablement.

  - `workspace_ids: array of string`

    Tagged IDs of the workspaces this rule is enabled for. May be empty for older rules that only carry the legacy `workspace_id` binding. Ignored at exchange time when `applies_to_all_workspaces` is true (the list may still be non-empty).

#### Errors

Any method can also return the general [HTTP errors](https://platform.claude.com/docs/en/api/errors?sdk=http).

Each code below is the value of `error.details.error_code` in the response body.

- `sandbox_egress_restricted` (HTTP status 403)

  The request came from a Claude sandbox with restricted network access, which is not allowed to make this request. Send it from outside the sandbox, or from a sandbox with unrestricted network access.

#### Example

```bash
curl https://api.anthropic.com/v1/organizations/federation_rules \
    -H 'Content-Type: application/json' \
    -H 'anthropic-version: 2026-10-21' \
    -H "Authorization: Bearer $ANTHROPIC_API_KEY" \
    -d '{
          "issuer_id": "fdis_01SDCCSbTxrXDpWc1phhtcfK",
          "match": {
            "claims": {
              "event_name": "push",
              "ref": "refs/heads/main",
              "repository_id": "123456789",
              "repository_owner_id": "987654321"
            }
          },
          "name": "prod-deploy-pipeline",
          "oauth_scope": "workspace:developer",
          "target": {
            "service_account_id": "svac_01SDCCSbTxrXDpWc1phhtcfK",
            "type": "service_account"
          },
          "workspace_id": "wrkspc_01AbCdEfGhJkLmNpQrStUvWx"
        }'
```

##### Response (200)

```json
{
  "id": "fdrl_01SDCCSbTxrXDpWc1phhtcfK",
  "applies_to_all_workspaces": true,
  "archived_at": "2019-12-27T18:11:19.117Z",
  "archived_by_actor_id": "archived_by_actor_id",
  "attributes": {
    "foo": "string"
  },
  "created_at": "2024-10-30T23:58:27.427722Z",
  "created_by_actor_id": "created_by_actor_id",
  "description": "description",
  "issuer_id": "issuer_id",
  "issuer_name": "issuer_name",
  "match": {
    "audience": "audience",
    "claims": {
      "foo": "string"
    },
    "condition": "condition",
    "subject_prefix": "subject_prefix"
  },
  "name": "prod-deploy-pipeline",
  "oauth_scope": "oauth_scope",
  "target": {
    "service_account_id": "svac_01SDCCSbTxrXDpWc1phhtcfK",
    "type": "service_account",
    "service_account_name": "service_account_name"
  },
  "token_lifetime_seconds": 0,
  "type": "federation_rule",
  "updated_at": "2024-10-30T23:58:27.427722Z",
  "updated_by_actor_id": "updated_by_actor_id",
  "workspace_id": "workspace_id",
  "workspace_ids": [
    "string"
  ]
}
```

### List Federation Rules

**GET** `/v1/organizations/federation_rules`

**Requires an OAuth access token with the `org:admin` scope**, from `ant auth login --scope org:admin` or a workload identity federation rule; Admin API keys are not accepted. See [Manage WIF with the Admin API](https://platform.claude.com/docs/en/manage-claude/wif-admin-api?sdk=http).

List federation rules in your organization.

Optionally filter by issuer with `issuer_id`. Archived rules are excluded
unless `include_archived=true`.

#### Query parameters

- `include_archived: optional boolean`

  Include archived resources. Defaults to false.

  default: false

- `issuer_id: optional string`

  Filter to rules referencing this federation issuer.

- `limit: optional number`

  Number of results per page.

  default: 20, minimum: 1, maximum: 100

- `page: optional string`

  Opaque cursor from a previous response's `next_page`.

#### Headers

- `"anthropic-version": optional string`

  The version of the Claude API you want to use.

  Read more about versioning and our version history [here](https://platform.claude.com/docs/en/api/versioning?sdk=http).

- `"anthropic-beta": optional array of AnthropicBeta`

  Optional header to specify the beta version(s) you want to use.

  - `string`

  - `"computer-use-2024-10-22"`

  - `"computer-use-2025-01-24"`

  - `"output-128k-2025-02-19"`

  - `"mcp-client-2025-04-04"`

  - `"mcp-client-2025-11-20"`

  - `"dev-full-thinking-2025-05-14"`

  - `"interleaved-thinking-2025-05-14"`

  - `"code-execution-2025-05-22"`

  - `"context-1m-2025-08-07"`

  - `"context-management-2025-06-27"`

  - `"model-context-window-exceeded-2025-08-26"`

  - `"fast-mode-2026-02-01"`

  - `"output-300k-2026-03-24"`

  - `"user-profiles-2026-03-24"`

  - `"user-profiles-2026-08-18"`

  - `"user-profiles-2026-09-04"`

  - `"advisor-tool-2026-03-01"`

  - `"managed-agents-2026-04-01"`

  - `"dreaming-2026-04-21"`

  - `"thinking-token-count-2026-05-13"`

  - `"server-side-fallback-2026-06-01"`

  - `"server-side-fallback-2026-07-01"`

  - `"fallback-credit-2026-06-01"`

  - `"fallback-credit-2026-07-01"`

  - `"agent-memory-2026-07-22"`

  - `"mid-conversation-tool-changes-2026-07-01"`

  - `"compact-2026-01-12"`

  - `"computer-use-2025-11-24"`

  - `"mcp-tunnels-2026-06-22"`

  - `"structured-outputs-2025-11-13"`

  - `"task-budgets-2026-03-13"`

  - `"thinking-display-updates-2026-08-18"`

  - `"mid-conversation-output-config-2026-07-01"`

  - `"thinking-binding-controls-2026-08-01"`

  - `"mid-conversation-system-clear-at-2026-08-21"`

  - `"compact-2026-09-04"`

  - `"inline-tools-2026-09-15"`

  - `"mcp-client-2026-09-15"`

  - `"ce-plugins-2026-09-01"`

  - `"spend-limit-reads-2026-09-26"`

  - `"telemetry-destinations-2026-08-11"`

  - `"webhooks-2026-10-07"`

  - `"admin-user-sign-out-2026-10-08"`

  - `"message-threads-2026-08-12"`

  - `"analytics-usage-cost-2026-08-24"`

  - `"experimental-claude-tag-2026-10-21"`

  - `"admin-ip-allowlist-2026-10-22"`

  - `"ce-claude-code-managed-settings-2026-10-06"`

  - `"ce-connectors-2026-09-16"`

  - `"ce-project-tags-2026-10-09"`

  - `"efs-2026-10-01"`

  - `"google-managed-data-controls-2026-09-01"`

  - `"mcp-client-2026-11-21"`

  - `"platform-efs-attestation-2026-11-05"`

  - `"resumption-2026-10-08"`

  - `"thinking-display-titles-2026-12-01"`

  - `"user-profiles-billing-2026-10-01"`

#### Returns

- `data: array of BetaFederationRule`

  - `type: "federation_rule"`

    default: federation_rule

  - `id: string`

    Tagged ID of the federation rule.

  - `applies_to_all_workspaces: boolean`

    When true, this rule is enabled for every workspace in the org (including ones created after the rule). `workspace_ids` is ignored at exchange time.

  - `archived_at: string or null`

    If set, this rule is archived and rejects token exchange.

    format: date-time

  - `archived_by_actor_id: string or null`

    Tagged ID (`user_`/`svac_`) of the actor that archived this rule.

  - `attributes: map[string] or null`

    CEL expressions extracting named values from claims. Not yet supported; always null.

  - `created_at: string`

    When this rule was created.

    format: date-time

  - `created_by_actor_id: string or null`

    Tagged ID (`user_`/`svac_`) of the actor that created this rule.

  - `description: string or null`

    Optional free-text description.

  - `issuer_id: string`

    Tagged ID of the issuer whose tokens this rule accepts.

  - `issuer_name: string or null`

    Issuer's display name at read time.

  - `match: BetaFederationRuleMatch`

    Conditions the verified JWT must satisfy for this rule to apply. All populated matcher fields must pass.

    - `audience: optional string or null`

      Exact match against the `aud` claim (any element if array). When omitted, the JWT's `aud` must still equal Anthropic's expected audience for the issuer; setting this field overrides that default.

      maxLength: 1024

    - `claims: optional map[string] or null`

      Exact-match `{claim: value}` pairs against top-level claims. Only string-valued claims can be matched; use `condition` for non-string claims.

    - `condition: optional string or null`

      CEL expression over claims for logic the structural fields can't express. Must evaluate to a boolean and may reference only the `claims` variable; a constant-true expression (such as `true`) is rejected with 400.

      maxLength: 4096

    - `subject_prefix: optional string or null`

      Match the verified JWT `sub` claim. Exact match unless the value ends with `*`, in which case it is a prefix match. Example: `repo:my-org/my-repo:ref:refs/heads/main`.

      maxLength: 1024

  - `name: string`

    Admin-chosen slug identifier.

  - `oauth_scope: string`

    Space-separated OAuth scopes granted on the minted token.

  - `target: BetaServiceAccountTarget`

    What this rule targets. Check `type` before reading the other fields. Tokens minted via a rule whose target `type` is `service_account` act as that service account.

    - `type: "service_account"`

    - `service_account_id: string`

      Tagged ID of the service account to mint tokens for.

    - `service_account_name: optional string or null`

      Service account's display name at read time. Ignored on writes.

  - `token_lifetime_seconds: number`

    Lifetime in seconds of access tokens minted via this rule. Minted tokens are capped at `max(60, min(this value, 2 × remaining assertion validity))` seconds.

  - `updated_at: string`

    When this rule was last updated.

    format: date-time

  - `updated_by_actor_id: string or null`

    Tagged ID (`user_`/`svac_`) of the actor that last updated this rule.

  - `workspace_id: string or null`

    Legacy single-workspace binding. Prefer `workspace_ids` and the `/federation_rules/{federation_rule_id}/workspaces` sub-resource for managing workspace enablement.

  - `workspace_ids: array of string`

    Tagged IDs of the workspaces this rule is enabled for. May be empty for older rules that only carry the legacy `workspace_id` binding. Ignored at exchange time when `applies_to_all_workspaces` is true (the list may still be non-empty).

- `next_page: string or null`

  Opaque cursor for the next page, or null if no more results.

#### Example

```bash
curl https://api.anthropic.com/v1/organizations/federation_rules \
    -H 'anthropic-version: 2026-10-21' \
    -H "Authorization: Bearer $ANTHROPIC_API_KEY"
```

##### Response (200)

```json
{
  "data": [
    {
      "id": "fdrl_01SDCCSbTxrXDpWc1phhtcfK",
      "applies_to_all_workspaces": true,
      "archived_at": "2019-12-27T18:11:19.117Z",
      "archived_by_actor_id": "archived_by_actor_id",
      "attributes": {
        "foo": "string"
      },
      "created_at": "2024-10-30T23:58:27.427722Z",
      "created_by_actor_id": "created_by_actor_id",
      "description": "description",
      "issuer_id": "issuer_id",
      "issuer_name": "issuer_name",
      "match": {
        "audience": "audience",
        "claims": {
          "foo": "string"
        },
        "condition": "condition",
        "subject_prefix": "subject_prefix"
      },
      "name": "prod-deploy-pipeline",
      "oauth_scope": "oauth_scope",
      "target": {
        "service_account_id": "svac_01SDCCSbTxrXDpWc1phhtcfK",
        "type": "service_account",
        "service_account_name": "service_account_name"
      },
      "token_lifetime_seconds": 0,
      "type": "federation_rule",
      "updated_at": "2024-10-30T23:58:27.427722Z",
      "updated_by_actor_id": "updated_by_actor_id",
      "workspace_id": "workspace_id",
      "workspace_ids": [
        "string"
      ]
    }
  ],
  "next_page": "next_page"
}
```

### Get Federation Rule

**GET** `/v1/organizations/federation_rules/{federation_rule_id}`

**Requires an OAuth access token with the `org:admin` scope**, from `ant auth login --scope org:admin` or a workload identity federation rule; Admin API keys are not accepted. See [Manage WIF with the Admin API](https://platform.claude.com/docs/en/manage-claude/wif-admin-api?sdk=http).

Retrieve a federation rule by its ID (`fdrl_...`).

#### Path parameters

- `federation_rule_id: string`

  ID of the federation rule.

#### Headers

- `"anthropic-version": optional string`

  The version of the Claude API you want to use.

  Read more about versioning and our version history [here](https://platform.claude.com/docs/en/api/versioning?sdk=http).

- `"anthropic-beta": optional array of AnthropicBeta`

  Optional header to specify the beta version(s) you want to use.

  - `string`

  - `"computer-use-2024-10-22"`

  - `"computer-use-2025-01-24"`

  - `"output-128k-2025-02-19"`

  - `"mcp-client-2025-04-04"`

  - `"mcp-client-2025-11-20"`

  - `"dev-full-thinking-2025-05-14"`

  - `"interleaved-thinking-2025-05-14"`

  - `"code-execution-2025-05-22"`

  - `"context-1m-2025-08-07"`

  - `"context-management-2025-06-27"`

  - `"model-context-window-exceeded-2025-08-26"`

  - `"fast-mode-2026-02-01"`

  - `"output-300k-2026-03-24"`

  - `"user-profiles-2026-03-24"`

  - `"user-profiles-2026-08-18"`

  - `"user-profiles-2026-09-04"`

  - `"advisor-tool-2026-03-01"`

  - `"managed-agents-2026-04-01"`

  - `"dreaming-2026-04-21"`

  - `"thinking-token-count-2026-05-13"`

  - `"server-side-fallback-2026-06-01"`

  - `"server-side-fallback-2026-07-01"`

  - `"fallback-credit-2026-06-01"`

  - `"fallback-credit-2026-07-01"`

  - `"agent-memory-2026-07-22"`

  - `"mid-conversation-tool-changes-2026-07-01"`

  - `"compact-2026-01-12"`

  - `"computer-use-2025-11-24"`

  - `"mcp-tunnels-2026-06-22"`

  - `"structured-outputs-2025-11-13"`

  - `"task-budgets-2026-03-13"`

  - `"thinking-display-updates-2026-08-18"`

  - `"mid-conversation-output-config-2026-07-01"`

  - `"thinking-binding-controls-2026-08-01"`

  - `"mid-conversation-system-clear-at-2026-08-21"`

  - `"compact-2026-09-04"`

  - `"inline-tools-2026-09-15"`

  - `"mcp-client-2026-09-15"`

  - `"ce-plugins-2026-09-01"`

  - `"spend-limit-reads-2026-09-26"`

  - `"telemetry-destinations-2026-08-11"`

  - `"webhooks-2026-10-07"`

  - `"admin-user-sign-out-2026-10-08"`

  - `"message-threads-2026-08-12"`

  - `"analytics-usage-cost-2026-08-24"`

  - `"experimental-claude-tag-2026-10-21"`

  - `"admin-ip-allowlist-2026-10-22"`

  - `"ce-claude-code-managed-settings-2026-10-06"`

  - `"ce-connectors-2026-09-16"`

  - `"ce-project-tags-2026-10-09"`

  - `"efs-2026-10-01"`

  - `"google-managed-data-controls-2026-09-01"`

  - `"mcp-client-2026-11-21"`

  - `"platform-efs-attestation-2026-11-05"`

  - `"resumption-2026-10-08"`

  - `"thinking-display-titles-2026-12-01"`

  - `"user-profiles-billing-2026-10-01"`

#### Returns

- `BetaFederationRule object`

  Authorization rule binding an external OIDC identity to Anthropic.

  Evaluates the match conditions and mints an OAuth access token for the
  resolved target, scoped to a single workspace where the rule is enabled
  (chosen by the caller at exchange time when the rule is enabled for more
  than one). For rules enabled via `workspace_ids` or
  `applies_to_all_workspaces`, the target service account must be a member
  of that workspace (it is implicitly a member of the default workspace);
  rules carrying only the legacy `workspace_id` binding do not enforce
  this.

  - `type: "federation_rule"`

    default: federation_rule

  - `id: string`

    Tagged ID of the federation rule.

  - `applies_to_all_workspaces: boolean`

    When true, this rule is enabled for every workspace in the org (including ones created after the rule). `workspace_ids` is ignored at exchange time.

  - `archived_at: string or null`

    If set, this rule is archived and rejects token exchange.

    format: date-time

  - `archived_by_actor_id: string or null`

    Tagged ID (`user_`/`svac_`) of the actor that archived this rule.

  - `attributes: map[string] or null`

    CEL expressions extracting named values from claims. Not yet supported; always null.

  - `created_at: string`

    When this rule was created.

    format: date-time

  - `created_by_actor_id: string or null`

    Tagged ID (`user_`/`svac_`) of the actor that created this rule.

  - `description: string or null`

    Optional free-text description.

  - `issuer_id: string`

    Tagged ID of the issuer whose tokens this rule accepts.

  - `issuer_name: string or null`

    Issuer's display name at read time.

  - `match: BetaFederationRuleMatch`

    Conditions the verified JWT must satisfy for this rule to apply. All populated matcher fields must pass.

    - `audience: optional string or null`

      Exact match against the `aud` claim (any element if array). When omitted, the JWT's `aud` must still equal Anthropic's expected audience for the issuer; setting this field overrides that default.

      maxLength: 1024

    - `claims: optional map[string] or null`

      Exact-match `{claim: value}` pairs against top-level claims. Only string-valued claims can be matched; use `condition` for non-string claims.

    - `condition: optional string or null`

      CEL expression over claims for logic the structural fields can't express. Must evaluate to a boolean and may reference only the `claims` variable; a constant-true expression (such as `true`) is rejected with 400.

      maxLength: 4096

    - `subject_prefix: optional string or null`

      Match the verified JWT `sub` claim. Exact match unless the value ends with `*`, in which case it is a prefix match. Example: `repo:my-org/my-repo:ref:refs/heads/main`.

      maxLength: 1024

  - `name: string`

    Admin-chosen slug identifier.

  - `oauth_scope: string`

    Space-separated OAuth scopes granted on the minted token.

  - `target: BetaServiceAccountTarget`

    What this rule targets. Check `type` before reading the other fields. Tokens minted via a rule whose target `type` is `service_account` act as that service account.

    - `type: "service_account"`

    - `service_account_id: string`

      Tagged ID of the service account to mint tokens for.

    - `service_account_name: optional string or null`

      Service account's display name at read time. Ignored on writes.

  - `token_lifetime_seconds: number`

    Lifetime in seconds of access tokens minted via this rule. Minted tokens are capped at `max(60, min(this value, 2 × remaining assertion validity))` seconds.

  - `updated_at: string`

    When this rule was last updated.

    format: date-time

  - `updated_by_actor_id: string or null`

    Tagged ID (`user_`/`svac_`) of the actor that last updated this rule.

  - `workspace_id: string or null`

    Legacy single-workspace binding. Prefer `workspace_ids` and the `/federation_rules/{federation_rule_id}/workspaces` sub-resource for managing workspace enablement.

  - `workspace_ids: array of string`

    Tagged IDs of the workspaces this rule is enabled for. May be empty for older rules that only carry the legacy `workspace_id` binding. Ignored at exchange time when `applies_to_all_workspaces` is true (the list may still be non-empty).

#### Example

```bash
curl https://api.anthropic.com/v1/organizations/federation_rules/$FEDERATION_RULE_ID \
    -H 'anthropic-version: 2026-10-21' \
    -H "Authorization: Bearer $ANTHROPIC_API_KEY"
```

##### Response (200)

```json
{
  "id": "fdrl_01SDCCSbTxrXDpWc1phhtcfK",
  "applies_to_all_workspaces": true,
  "archived_at": "2019-12-27T18:11:19.117Z",
  "archived_by_actor_id": "archived_by_actor_id",
  "attributes": {
    "foo": "string"
  },
  "created_at": "2024-10-30T23:58:27.427722Z",
  "created_by_actor_id": "created_by_actor_id",
  "description": "description",
  "issuer_id": "issuer_id",
  "issuer_name": "issuer_name",
  "match": {
    "audience": "audience",
    "claims": {
      "foo": "string"
    },
    "condition": "condition",
    "subject_prefix": "subject_prefix"
  },
  "name": "prod-deploy-pipeline",
  "oauth_scope": "oauth_scope",
  "target": {
    "service_account_id": "svac_01SDCCSbTxrXDpWc1phhtcfK",
    "type": "service_account",
    "service_account_name": "service_account_name"
  },
  "token_lifetime_seconds": 0,
  "type": "federation_rule",
  "updated_at": "2024-10-30T23:58:27.427722Z",
  "updated_by_actor_id": "updated_by_actor_id",
  "workspace_id": "workspace_id",
  "workspace_ids": [
    "string"
  ]
}
```

### Update Federation Rule

**POST** `/v1/organizations/federation_rules/{federation_rule_id}`

**Requires an OAuth access token with the `org:admin` scope**, from `ant auth login --scope org:admin` or a workload identity federation rule; Admin API keys are not accepted. See [Manage WIF with the Admin API](https://platform.claude.com/docs/en/manage-claude/wif-admin-api?sdk=http).

Partially update a federation rule.

`issuer_id` is immutable. `match` and `target` are replaced as whole
objects when set. Referenced service accounts and workspaces must exist
in your organization; invalid references are rejected with a 400 error.
Archived rules cannot be updated; this returns 400. Create a new rule
instead. Rules on well-known shared issuers (GitHub Actions, GitLab,
Buildkite, Terraform Cloud, Google) must constrain tenant identity via
an identity-bearing claim, a tenant-pinning subject prefix (such as
`repo:YOUR_ORG/...`), or a CEL condition referencing one of those
identity claims (e.g. `claims.repository_owner`). On these issuers the
requirement is re-checked on every update; if an existing rule's stored
match does not yet constrain tenant identity, any update (even a rename
or description change) must also supply a conforming `match` in the same
request. With an OAuth token, you can
manage rules whose `oauth_scope` is `workspace:developer` or
`workspace:inference`. For other scopes, you may need a Console session. See
[Permissions and
constraints](https://platform.claude.com/docs/en/manage-claude/wif-admin-api?sdk=http#permissions-and-constraints).

#### Path parameters

- `federation_rule_id: string`

  ID of the federation rule to update.

#### Headers

- `"anthropic-version": optional string`

  The version of the Claude API you want to use.

  Read more about versioning and our version history [here](https://platform.claude.com/docs/en/api/versioning?sdk=http).

- `"anthropic-beta": optional array of AnthropicBeta`

  Optional header to specify the beta version(s) you want to use.

  - `string`

  - `"computer-use-2024-10-22"`

  - `"computer-use-2025-01-24"`

  - `"output-128k-2025-02-19"`

  - `"mcp-client-2025-04-04"`

  - `"mcp-client-2025-11-20"`

  - `"dev-full-thinking-2025-05-14"`

  - `"interleaved-thinking-2025-05-14"`

  - `"code-execution-2025-05-22"`

  - `"context-1m-2025-08-07"`

  - `"context-management-2025-06-27"`

  - `"model-context-window-exceeded-2025-08-26"`

  - `"fast-mode-2026-02-01"`

  - `"output-300k-2026-03-24"`

  - `"user-profiles-2026-03-24"`

  - `"user-profiles-2026-08-18"`

  - `"user-profiles-2026-09-04"`

  - `"advisor-tool-2026-03-01"`

  - `"managed-agents-2026-04-01"`

  - `"dreaming-2026-04-21"`

  - `"thinking-token-count-2026-05-13"`

  - `"server-side-fallback-2026-06-01"`

  - `"server-side-fallback-2026-07-01"`

  - `"fallback-credit-2026-06-01"`

  - `"fallback-credit-2026-07-01"`

  - `"agent-memory-2026-07-22"`

  - `"mid-conversation-tool-changes-2026-07-01"`

  - `"compact-2026-01-12"`

  - `"computer-use-2025-11-24"`

  - `"mcp-tunnels-2026-06-22"`

  - `"structured-outputs-2025-11-13"`

  - `"task-budgets-2026-03-13"`

  - `"thinking-display-updates-2026-08-18"`

  - `"mid-conversation-output-config-2026-07-01"`

  - `"thinking-binding-controls-2026-08-01"`

  - `"mid-conversation-system-clear-at-2026-08-21"`

  - `"compact-2026-09-04"`

  - `"inline-tools-2026-09-15"`

  - `"mcp-client-2026-09-15"`

  - `"ce-plugins-2026-09-01"`

  - `"spend-limit-reads-2026-09-26"`

  - `"telemetry-destinations-2026-08-11"`

  - `"webhooks-2026-10-07"`

  - `"admin-user-sign-out-2026-10-08"`

  - `"message-threads-2026-08-12"`

  - `"analytics-usage-cost-2026-08-24"`

  - `"experimental-claude-tag-2026-10-21"`

  - `"admin-ip-allowlist-2026-10-22"`

  - `"ce-claude-code-managed-settings-2026-10-06"`

  - `"ce-connectors-2026-09-16"`

  - `"ce-project-tags-2026-10-09"`

  - `"efs-2026-10-01"`

  - `"google-managed-data-controls-2026-09-01"`

  - `"mcp-client-2026-11-21"`

  - `"platform-efs-attestation-2026-11-05"`

  - `"resumption-2026-10-08"`

  - `"thinking-display-titles-2026-12-01"`

  - `"user-profiles-billing-2026-10-01"`

#### Body parameters

- `applies_to_all_workspaces: optional boolean or null`

  When true, enables this rule for every workspace in the org (including workspaces created later). Setting `false` is rejected with 400 if no workspace would remain enabled; a rule with only a legacy `workspace_id` binding continues to mint.

- `attributes: optional map[string] or null`

  Replaces the CEL expressions `{name: expr}` extracting named values from claims. Send null to clear them. Not yet supported; any non-empty value is rejected with 400.

- `description: optional string or null`

  Replaces the description. Omit to leave unchanged; send `null` to clear (the field is stored as an empty string).

  maxLength: 2000

- `match: optional BetaFederationRuleMatch or null`

  Replaces the entire match object. All populated matcher fields must pass.

  - `audience: optional string or null`

    Exact match against the `aud` claim (any element if array). When omitted, the JWT's `aud` must still equal Anthropic's expected audience for the issuer; setting this field overrides that default.

    maxLength: 1024

  - `claims: optional map[string] or null`

    Exact-match `{claim: value}` pairs against top-level claims. Only string-valued claims can be matched; use `condition` for non-string claims.

  - `condition: optional string or null`

    CEL expression over claims for logic the structural fields can't express. Must evaluate to a boolean and may reference only the `claims` variable; a constant-true expression (such as `true`) is rejected with 400.

    maxLength: 4096

  - `subject_prefix: optional string or null`

    Match the verified JWT `sub` claim. Exact match unless the value ends with `*`, in which case it is a prefix match. Example: `repo:my-org/my-repo:ref:refs/heads/main`.

    maxLength: 1024

- `name: optional string or null`

  Replaces the slug identifier (lowercase, digits, hyphens). Unique within the organization; a duplicate name returns 409.

  minLength: 1, maxLength: 255

- `oauth_scope: optional string or null`

  Replaces the space-separated OAuth scopes granted on minted tokens. With an OAuth token, you can set `workspace:developer` or `workspace:inference`. To set other scopes, such as `org:admin`, you may need a Console session. See [Permissions and constraints](https://platform.claude.com/docs/en/manage-claude/wif-admin-api?sdk=http#permissions-and-constraints).

  minLength: 1

- `target: optional BetaServiceAccountTarget or null`

  Replaces the entire target object. Currently always a `service_account` target.

  - `type: "service_account"`

  - `service_account_id: string`

    Tagged ID of the service account to mint tokens for.

  - `service_account_name: optional string or null`

    Service account's display name at read time. Ignored on writes.

- `token_lifetime_seconds: optional number or null`

  Replaces the lifetime in seconds for access tokens minted via this rule (60-86400). Minted tokens are capped at `max(60, min(this value, 2 × remaining assertion validity))` seconds.

  minimum: 60, maximum: 86400

- `workspace_id: optional string or null`

  Replaces the existing single workspace enablement (the previous one is removed). Rejected with 400 if the rule is enabled for more than one workspace; use the `/federation_rules/{federation_rule_id}/workspaces` sub-resource instead.

#### Returns

- `BetaFederationRule object`

  Authorization rule binding an external OIDC identity to Anthropic.

  Evaluates the match conditions and mints an OAuth access token for the
  resolved target, scoped to a single workspace where the rule is enabled
  (chosen by the caller at exchange time when the rule is enabled for more
  than one). For rules enabled via `workspace_ids` or
  `applies_to_all_workspaces`, the target service account must be a member
  of that workspace (it is implicitly a member of the default workspace);
  rules carrying only the legacy `workspace_id` binding do not enforce
  this.

  - `type: "federation_rule"`

    default: federation_rule

  - `id: string`

    Tagged ID of the federation rule.

  - `applies_to_all_workspaces: boolean`

    When true, this rule is enabled for every workspace in the org (including ones created after the rule). `workspace_ids` is ignored at exchange time.

  - `archived_at: string or null`

    If set, this rule is archived and rejects token exchange.

    format: date-time

  - `archived_by_actor_id: string or null`

    Tagged ID (`user_`/`svac_`) of the actor that archived this rule.

  - `attributes: map[string] or null`

    CEL expressions extracting named values from claims. Not yet supported; always null.

  - `created_at: string`

    When this rule was created.

    format: date-time

  - `created_by_actor_id: string or null`

    Tagged ID (`user_`/`svac_`) of the actor that created this rule.

  - `description: string or null`

    Optional free-text description.

  - `issuer_id: string`

    Tagged ID of the issuer whose tokens this rule accepts.

  - `issuer_name: string or null`

    Issuer's display name at read time.

  - `match: BetaFederationRuleMatch`

    Conditions the verified JWT must satisfy for this rule to apply. All populated matcher fields must pass.

    - `audience: optional string or null`

      Exact match against the `aud` claim (any element if array). When omitted, the JWT's `aud` must still equal Anthropic's expected audience for the issuer; setting this field overrides that default.

      maxLength: 1024

    - `claims: optional map[string] or null`

      Exact-match `{claim: value}` pairs against top-level claims. Only string-valued claims can be matched; use `condition` for non-string claims.

    - `condition: optional string or null`

      CEL expression over claims for logic the structural fields can't express. Must evaluate to a boolean and may reference only the `claims` variable; a constant-true expression (such as `true`) is rejected with 400.

      maxLength: 4096

    - `subject_prefix: optional string or null`

      Match the verified JWT `sub` claim. Exact match unless the value ends with `*`, in which case it is a prefix match. Example: `repo:my-org/my-repo:ref:refs/heads/main`.

      maxLength: 1024

  - `name: string`

    Admin-chosen slug identifier.

  - `oauth_scope: string`

    Space-separated OAuth scopes granted on the minted token.

  - `target: BetaServiceAccountTarget`

    What this rule targets. Check `type` before reading the other fields. Tokens minted via a rule whose target `type` is `service_account` act as that service account.

    - `type: "service_account"`

    - `service_account_id: string`

      Tagged ID of the service account to mint tokens for.

    - `service_account_name: optional string or null`

      Service account's display name at read time. Ignored on writes.

  - `token_lifetime_seconds: number`

    Lifetime in seconds of access tokens minted via this rule. Minted tokens are capped at `max(60, min(this value, 2 × remaining assertion validity))` seconds.

  - `updated_at: string`

    When this rule was last updated.

    format: date-time

  - `updated_by_actor_id: string or null`

    Tagged ID (`user_`/`svac_`) of the actor that last updated this rule.

  - `workspace_id: string or null`

    Legacy single-workspace binding. Prefer `workspace_ids` and the `/federation_rules/{federation_rule_id}/workspaces` sub-resource for managing workspace enablement.

  - `workspace_ids: array of string`

    Tagged IDs of the workspaces this rule is enabled for. May be empty for older rules that only carry the legacy `workspace_id` binding. Ignored at exchange time when `applies_to_all_workspaces` is true (the list may still be non-empty).

#### Errors

Any method can also return the general [HTTP errors](https://platform.claude.com/docs/en/api/errors?sdk=http).

Each code below is the value of `error.details.error_code` in the response body.

- `sandbox_egress_restricted` (HTTP status 403)

  The request came from a Claude sandbox with restricted network access, which is not allowed to make this request. Send it from outside the sandbox, or from a sandbox with unrestricted network access.

#### Example

```bash
curl https://api.anthropic.com/v1/organizations/federation_rules/$FEDERATION_RULE_ID \
    -H 'Content-Type: application/json' \
    -H 'anthropic-version: 2026-10-21' \
    -H "Authorization: Bearer $ANTHROPIC_API_KEY" \
    -d '{}'
```

##### Response (200)

```json
{
  "id": "fdrl_01SDCCSbTxrXDpWc1phhtcfK",
  "applies_to_all_workspaces": true,
  "archived_at": "2019-12-27T18:11:19.117Z",
  "archived_by_actor_id": "archived_by_actor_id",
  "attributes": {
    "foo": "string"
  },
  "created_at": "2024-10-30T23:58:27.427722Z",
  "created_by_actor_id": "created_by_actor_id",
  "description": "description",
  "issuer_id": "issuer_id",
  "issuer_name": "issuer_name",
  "match": {
    "audience": "audience",
    "claims": {
      "foo": "string"
    },
    "condition": "condition",
    "subject_prefix": "subject_prefix"
  },
  "name": "prod-deploy-pipeline",
  "oauth_scope": "oauth_scope",
  "target": {
    "service_account_id": "svac_01SDCCSbTxrXDpWc1phhtcfK",
    "type": "service_account",
    "service_account_name": "service_account_name"
  },
  "token_lifetime_seconds": 0,
  "type": "federation_rule",
  "updated_at": "2024-10-30T23:58:27.427722Z",
  "updated_by_actor_id": "updated_by_actor_id",
  "workspace_id": "workspace_id",
  "workspace_ids": [
    "string"
  ]
}
```

### Archive Federation Rule

**POST** `/v1/organizations/federation_rules/{federation_rule_id}/archive`

**Requires an OAuth access token with the `org:admin` scope**, from `ant auth login --scope org:admin` or a workload identity federation rule; Admin API keys are not accepted. See [Manage WIF with the Admin API](https://platform.claude.com/docs/en/manage-claude/wif-admin-api?sdk=http).

Archive a federation rule.

Token exchange through this rule stops immediately. Idempotent;
re-archiving returns the rule with its original `archived_at`. Archiving
clears the rule's workspace targeting (`workspace_id` and
`workspace_ids` are emptied). Tokens already minted before archive
remain valid until they expire. With an OAuth token, you can
manage rules whose `oauth_scope` is `workspace:developer` or
`workspace:inference`. For other scopes, you may need a Console session. See
[Permissions and
constraints](https://platform.claude.com/docs/en/manage-claude/wif-admin-api?sdk=http#permissions-and-constraints).

#### Path parameters

- `federation_rule_id: string`

  ID of the federation rule to archive.

#### Headers

- `"anthropic-version": optional string`

  The version of the Claude API you want to use.

  Read more about versioning and our version history [here](https://platform.claude.com/docs/en/api/versioning?sdk=http).

- `"anthropic-beta": optional array of AnthropicBeta`

  Optional header to specify the beta version(s) you want to use.

  - `string`

  - `"computer-use-2024-10-22"`

  - `"computer-use-2025-01-24"`

  - `"output-128k-2025-02-19"`

  - `"mcp-client-2025-04-04"`

  - `"mcp-client-2025-11-20"`

  - `"dev-full-thinking-2025-05-14"`

  - `"interleaved-thinking-2025-05-14"`

  - `"code-execution-2025-05-22"`

  - `"context-1m-2025-08-07"`

  - `"context-management-2025-06-27"`

  - `"model-context-window-exceeded-2025-08-26"`

  - `"fast-mode-2026-02-01"`

  - `"output-300k-2026-03-24"`

  - `"user-profiles-2026-03-24"`

  - `"user-profiles-2026-08-18"`

  - `"user-profiles-2026-09-04"`

  - `"advisor-tool-2026-03-01"`

  - `"managed-agents-2026-04-01"`

  - `"dreaming-2026-04-21"`

  - `"thinking-token-count-2026-05-13"`

  - `"server-side-fallback-2026-06-01"`

  - `"server-side-fallback-2026-07-01"`

  - `"fallback-credit-2026-06-01"`

  - `"fallback-credit-2026-07-01"`

  - `"agent-memory-2026-07-22"`

  - `"mid-conversation-tool-changes-2026-07-01"`

  - `"compact-2026-01-12"`

  - `"computer-use-2025-11-24"`

  - `"mcp-tunnels-2026-06-22"`

  - `"structured-outputs-2025-11-13"`

  - `"task-budgets-2026-03-13"`

  - `"thinking-display-updates-2026-08-18"`

  - `"mid-conversation-output-config-2026-07-01"`

  - `"thinking-binding-controls-2026-08-01"`

  - `"mid-conversation-system-clear-at-2026-08-21"`

  - `"compact-2026-09-04"`

  - `"inline-tools-2026-09-15"`

  - `"mcp-client-2026-09-15"`

  - `"ce-plugins-2026-09-01"`

  - `"spend-limit-reads-2026-09-26"`

  - `"telemetry-destinations-2026-08-11"`

  - `"webhooks-2026-10-07"`

  - `"admin-user-sign-out-2026-10-08"`

  - `"message-threads-2026-08-12"`

  - `"analytics-usage-cost-2026-08-24"`

  - `"experimental-claude-tag-2026-10-21"`

  - `"admin-ip-allowlist-2026-10-22"`

  - `"ce-claude-code-managed-settings-2026-10-06"`

  - `"ce-connectors-2026-09-16"`

  - `"ce-project-tags-2026-10-09"`

  - `"efs-2026-10-01"`

  - `"google-managed-data-controls-2026-09-01"`

  - `"mcp-client-2026-11-21"`

  - `"platform-efs-attestation-2026-11-05"`

  - `"resumption-2026-10-08"`

  - `"thinking-display-titles-2026-12-01"`

  - `"user-profiles-billing-2026-10-01"`

#### Returns

- `BetaFederationRule object`

  Authorization rule binding an external OIDC identity to Anthropic.

  Evaluates the match conditions and mints an OAuth access token for the
  resolved target, scoped to a single workspace where the rule is enabled
  (chosen by the caller at exchange time when the rule is enabled for more
  than one). For rules enabled via `workspace_ids` or
  `applies_to_all_workspaces`, the target service account must be a member
  of that workspace (it is implicitly a member of the default workspace);
  rules carrying only the legacy `workspace_id` binding do not enforce
  this.

  - `type: "federation_rule"`

    default: federation_rule

  - `id: string`

    Tagged ID of the federation rule.

  - `applies_to_all_workspaces: boolean`

    When true, this rule is enabled for every workspace in the org (including ones created after the rule). `workspace_ids` is ignored at exchange time.

  - `archived_at: string or null`

    If set, this rule is archived and rejects token exchange.

    format: date-time

  - `archived_by_actor_id: string or null`

    Tagged ID (`user_`/`svac_`) of the actor that archived this rule.

  - `attributes: map[string] or null`

    CEL expressions extracting named values from claims. Not yet supported; always null.

  - `created_at: string`

    When this rule was created.

    format: date-time

  - `created_by_actor_id: string or null`

    Tagged ID (`user_`/`svac_`) of the actor that created this rule.

  - `description: string or null`

    Optional free-text description.

  - `issuer_id: string`

    Tagged ID of the issuer whose tokens this rule accepts.

  - `issuer_name: string or null`

    Issuer's display name at read time.

  - `match: BetaFederationRuleMatch`

    Conditions the verified JWT must satisfy for this rule to apply. All populated matcher fields must pass.

    - `audience: optional string or null`

      Exact match against the `aud` claim (any element if array). When omitted, the JWT's `aud` must still equal Anthropic's expected audience for the issuer; setting this field overrides that default.

      maxLength: 1024

    - `claims: optional map[string] or null`

      Exact-match `{claim: value}` pairs against top-level claims. Only string-valued claims can be matched; use `condition` for non-string claims.

    - `condition: optional string or null`

      CEL expression over claims for logic the structural fields can't express. Must evaluate to a boolean and may reference only the `claims` variable; a constant-true expression (such as `true`) is rejected with 400.

      maxLength: 4096

    - `subject_prefix: optional string or null`

      Match the verified JWT `sub` claim. Exact match unless the value ends with `*`, in which case it is a prefix match. Example: `repo:my-org/my-repo:ref:refs/heads/main`.

      maxLength: 1024

  - `name: string`

    Admin-chosen slug identifier.

  - `oauth_scope: string`

    Space-separated OAuth scopes granted on the minted token.

  - `target: BetaServiceAccountTarget`

    What this rule targets. Check `type` before reading the other fields. Tokens minted via a rule whose target `type` is `service_account` act as that service account.

    - `type: "service_account"`

    - `service_account_id: string`

      Tagged ID of the service account to mint tokens for.

    - `service_account_name: optional string or null`

      Service account's display name at read time. Ignored on writes.

  - `token_lifetime_seconds: number`

    Lifetime in seconds of access tokens minted via this rule. Minted tokens are capped at `max(60, min(this value, 2 × remaining assertion validity))` seconds.

  - `updated_at: string`

    When this rule was last updated.

    format: date-time

  - `updated_by_actor_id: string or null`

    Tagged ID (`user_`/`svac_`) of the actor that last updated this rule.

  - `workspace_id: string or null`

    Legacy single-workspace binding. Prefer `workspace_ids` and the `/federation_rules/{federation_rule_id}/workspaces` sub-resource for managing workspace enablement.

  - `workspace_ids: array of string`

    Tagged IDs of the workspaces this rule is enabled for. May be empty for older rules that only carry the legacy `workspace_id` binding. Ignored at exchange time when `applies_to_all_workspaces` is true (the list may still be non-empty).

#### Errors

Any method can also return the general [HTTP errors](https://platform.claude.com/docs/en/api/errors?sdk=http).

Each code below is the value of `error.details.error_code` in the response body.

- `sandbox_egress_restricted` (HTTP status 403)

  The request came from a Claude sandbox with restricted network access, which is not allowed to make this request. Send it from outside the sandbox, or from a sandbox with unrestricted network access.

#### Example

```bash
curl https://api.anthropic.com/v1/organizations/federation_rules/$FEDERATION_RULE_ID/archive \
    -X POST \
    -H 'Content-Length: 0' \
    -H 'anthropic-version: 2026-10-21' \
    -H "Authorization: Bearer $ANTHROPIC_API_KEY"
```

##### Response (200)

```json
{
  "id": "fdrl_01SDCCSbTxrXDpWc1phhtcfK",
  "applies_to_all_workspaces": true,
  "archived_at": "2019-12-27T18:11:19.117Z",
  "archived_by_actor_id": "archived_by_actor_id",
  "attributes": {
    "foo": "string"
  },
  "created_at": "2024-10-30T23:58:27.427722Z",
  "created_by_actor_id": "created_by_actor_id",
  "description": "description",
  "issuer_id": "issuer_id",
  "issuer_name": "issuer_name",
  "match": {
    "audience": "audience",
    "claims": {
      "foo": "string"
    },
    "condition": "condition",
    "subject_prefix": "subject_prefix"
  },
  "name": "prod-deploy-pipeline",
  "oauth_scope": "oauth_scope",
  "target": {
    "service_account_id": "svac_01SDCCSbTxrXDpWc1phhtcfK",
    "type": "service_account",
    "service_account_name": "service_account_name"
  },
  "token_lifetime_seconds": 0,
  "type": "federation_rule",
  "updated_at": "2024-10-30T23:58:27.427722Z",
  "updated_by_actor_id": "updated_by_actor_id",
  "workspace_id": "workspace_id",
  "workspace_ids": [
    "string"
  ]
}
```

## Federation › Rules › Workspaces

### Add Federation Rule Workspace

**POST** `/v1/organizations/federation_rules/{federation_rule_id}/workspaces`

**Requires an OAuth access token with the `org:admin` scope**, from `ant auth login --scope org:admin` or a workload identity federation rule; Admin API keys are not accepted. See [Manage WIF with the Admin API](https://platform.claude.com/docs/en/manage-claude/wif-admin-api?sdk=http).

Enable a federation rule for a workspace.

Idempotent; re-enabling returns the existing enablement. The rule and
workspace must both belong to your organization. Membership of the
rule's target service account in this workspace is not checked at
enablement: token exchange into this workspace is rejected unless the
target is a member (it is implicitly a member of the default workspace).
Archived rules are rejected with 400. With an OAuth token, you can
manage rules whose `oauth_scope` is `workspace:developer` or
`workspace:inference`. For other scopes, you may need a Console session. See
[Permissions and
constraints](https://platform.claude.com/docs/en/manage-claude/wif-admin-api?sdk=http#permissions-and-constraints).

#### Path parameters

- `federation_rule_id: string`

  ID of the federation rule.

#### Headers

- `"anthropic-version": optional string`

  The version of the Claude API you want to use.

  Read more about versioning and our version history [here](https://platform.claude.com/docs/en/api/versioning?sdk=http).

- `"anthropic-beta": optional array of AnthropicBeta`

  Optional header to specify the beta version(s) you want to use.

  - `string`

  - `"computer-use-2024-10-22"`

  - `"computer-use-2025-01-24"`

  - `"output-128k-2025-02-19"`

  - `"mcp-client-2025-04-04"`

  - `"mcp-client-2025-11-20"`

  - `"dev-full-thinking-2025-05-14"`

  - `"interleaved-thinking-2025-05-14"`

  - `"code-execution-2025-05-22"`

  - `"context-1m-2025-08-07"`

  - `"context-management-2025-06-27"`

  - `"model-context-window-exceeded-2025-08-26"`

  - `"fast-mode-2026-02-01"`

  - `"output-300k-2026-03-24"`

  - `"user-profiles-2026-03-24"`

  - `"user-profiles-2026-08-18"`

  - `"user-profiles-2026-09-04"`

  - `"advisor-tool-2026-03-01"`

  - `"managed-agents-2026-04-01"`

  - `"dreaming-2026-04-21"`

  - `"thinking-token-count-2026-05-13"`

  - `"server-side-fallback-2026-06-01"`

  - `"server-side-fallback-2026-07-01"`

  - `"fallback-credit-2026-06-01"`

  - `"fallback-credit-2026-07-01"`

  - `"agent-memory-2026-07-22"`

  - `"mid-conversation-tool-changes-2026-07-01"`

  - `"compact-2026-01-12"`

  - `"computer-use-2025-11-24"`

  - `"mcp-tunnels-2026-06-22"`

  - `"structured-outputs-2025-11-13"`

  - `"task-budgets-2026-03-13"`

  - `"thinking-display-updates-2026-08-18"`

  - `"mid-conversation-output-config-2026-07-01"`

  - `"thinking-binding-controls-2026-08-01"`

  - `"mid-conversation-system-clear-at-2026-08-21"`

  - `"compact-2026-09-04"`

  - `"inline-tools-2026-09-15"`

  - `"mcp-client-2026-09-15"`

  - `"ce-plugins-2026-09-01"`

  - `"spend-limit-reads-2026-09-26"`

  - `"telemetry-destinations-2026-08-11"`

  - `"webhooks-2026-10-07"`

  - `"admin-user-sign-out-2026-10-08"`

  - `"message-threads-2026-08-12"`

  - `"analytics-usage-cost-2026-08-24"`

  - `"experimental-claude-tag-2026-10-21"`

  - `"admin-ip-allowlist-2026-10-22"`

  - `"ce-claude-code-managed-settings-2026-10-06"`

  - `"ce-connectors-2026-09-16"`

  - `"ce-project-tags-2026-10-09"`

  - `"efs-2026-10-01"`

  - `"google-managed-data-controls-2026-09-01"`

  - `"mcp-client-2026-11-21"`

  - `"platform-efs-attestation-2026-11-05"`

  - `"resumption-2026-10-08"`

  - `"thinking-display-titles-2026-12-01"`

  - `"user-profiles-billing-2026-10-01"`

#### Body parameters

- `workspace_id: string`

  Tagged ID of the workspace to enable this rule for.

#### Returns

- `BetaFederationRuleWorkspace object`

  - `type: "federation_rule_workspace"`

    default: federation_rule_workspace

  - `created_at: string`

    When this workspace was enabled for the rule.

    format: date-time

  - `created_by_actor_id: string or null`

    Tagged ID (`user_...` or `svac_...`) of the actor that enabled this workspace for the rule, if known.

  - `federation_rule_id: string`

    Tagged ID of the federation rule.

  - `workspace_id: string`

    Tagged ID of the workspace this rule is enabled for.

  - `workspace_name: string or null`

    Workspace display name. Populated when listing; null in the enable response.

#### Errors

Any method can also return the general [HTTP errors](https://platform.claude.com/docs/en/api/errors?sdk=http).

Each code below is the value of `error.details.error_code` in the response body.

- `sandbox_egress_restricted` (HTTP status 403)

  The request came from a Claude sandbox with restricted network access, which is not allowed to make this request. Send it from outside the sandbox, or from a sandbox with unrestricted network access.

#### Example

```bash
curl https://api.anthropic.com/v1/organizations/federation_rules/$FEDERATION_RULE_ID/workspaces \
    -H 'Content-Type: application/json' \
    -H 'anthropic-version: 2026-10-21' \
    -H "Authorization: Bearer $ANTHROPIC_API_KEY" \
    -d '{
          "workspace_id": "wrkspc_01AbCdEfGhJkLmNpQrStUvWx"
        }'
```

##### Response (200)

```json
{
  "created_at": "2024-10-30T23:58:27.427722Z",
  "created_by_actor_id": "created_by_actor_id",
  "federation_rule_id": "federation_rule_id",
  "type": "federation_rule_workspace",
  "workspace_id": "workspace_id",
  "workspace_name": "workspace_name"
}
```

### List Federation Rule Workspaces

**GET** `/v1/organizations/federation_rules/{federation_rule_id}/workspaces`

**Requires an OAuth access token with the `org:admin` scope**, from `ant auth login --scope org:admin` or a workload identity federation rule; Admin API keys are not accepted. See [Manage WIF with the Admin API](https://platform.claude.com/docs/en/manage-claude/wif-admin-api?sdk=http).

List workspaces where this federation rule is enabled.

Returns all workspace enablements in a single response; the `limit` and
`page` parameters are accepted but have no effect, and `next_page` is
always `null`. Returns explicit per-workspace enablements only; for
rules with `applies_to_all_workspaces` or a legacy single
`workspace_id`, check those fields on the rule itself.

#### Path parameters

- `federation_rule_id: string`

  ID of the federation rule.

#### Query parameters

- `limit: optional number`

  Number of results per page.

  default: 20, minimum: 1, maximum: 100

- `page: optional string`

  Opaque cursor from a previous response's `next_page`.

#### Headers

- `"anthropic-version": optional string`

  The version of the Claude API you want to use.

  Read more about versioning and our version history [here](https://platform.claude.com/docs/en/api/versioning?sdk=http).

- `"anthropic-beta": optional array of AnthropicBeta`

  Optional header to specify the beta version(s) you want to use.

  - `string`

  - `"computer-use-2024-10-22"`

  - `"computer-use-2025-01-24"`

  - `"output-128k-2025-02-19"`

  - `"mcp-client-2025-04-04"`

  - `"mcp-client-2025-11-20"`

  - `"dev-full-thinking-2025-05-14"`

  - `"interleaved-thinking-2025-05-14"`

  - `"code-execution-2025-05-22"`

  - `"context-1m-2025-08-07"`

  - `"context-management-2025-06-27"`

  - `"model-context-window-exceeded-2025-08-26"`

  - `"fast-mode-2026-02-01"`

  - `"output-300k-2026-03-24"`

  - `"user-profiles-2026-03-24"`

  - `"user-profiles-2026-08-18"`

  - `"user-profiles-2026-09-04"`

  - `"advisor-tool-2026-03-01"`

  - `"managed-agents-2026-04-01"`

  - `"dreaming-2026-04-21"`

  - `"thinking-token-count-2026-05-13"`

  - `"server-side-fallback-2026-06-01"`

  - `"server-side-fallback-2026-07-01"`

  - `"fallback-credit-2026-06-01"`

  - `"fallback-credit-2026-07-01"`

  - `"agent-memory-2026-07-22"`

  - `"mid-conversation-tool-changes-2026-07-01"`

  - `"compact-2026-01-12"`

  - `"computer-use-2025-11-24"`

  - `"mcp-tunnels-2026-06-22"`

  - `"structured-outputs-2025-11-13"`

  - `"task-budgets-2026-03-13"`

  - `"thinking-display-updates-2026-08-18"`

  - `"mid-conversation-output-config-2026-07-01"`

  - `"thinking-binding-controls-2026-08-01"`

  - `"mid-conversation-system-clear-at-2026-08-21"`

  - `"compact-2026-09-04"`

  - `"inline-tools-2026-09-15"`

  - `"mcp-client-2026-09-15"`

  - `"ce-plugins-2026-09-01"`

  - `"spend-limit-reads-2026-09-26"`

  - `"telemetry-destinations-2026-08-11"`

  - `"webhooks-2026-10-07"`

  - `"admin-user-sign-out-2026-10-08"`

  - `"message-threads-2026-08-12"`

  - `"analytics-usage-cost-2026-08-24"`

  - `"experimental-claude-tag-2026-10-21"`

  - `"admin-ip-allowlist-2026-10-22"`

  - `"ce-claude-code-managed-settings-2026-10-06"`

  - `"ce-connectors-2026-09-16"`

  - `"ce-project-tags-2026-10-09"`

  - `"efs-2026-10-01"`

  - `"google-managed-data-controls-2026-09-01"`

  - `"mcp-client-2026-11-21"`

  - `"platform-efs-attestation-2026-11-05"`

  - `"resumption-2026-10-08"`

  - `"thinking-display-titles-2026-12-01"`

  - `"user-profiles-billing-2026-10-01"`

#### Returns

- `data: array of BetaFederationRuleWorkspace`

  - `type: "federation_rule_workspace"`

    default: federation_rule_workspace

  - `created_at: string`

    When this workspace was enabled for the rule.

    format: date-time

  - `created_by_actor_id: string or null`

    Tagged ID (`user_...` or `svac_...`) of the actor that enabled this workspace for the rule, if known.

  - `federation_rule_id: string`

    Tagged ID of the federation rule.

  - `workspace_id: string`

    Tagged ID of the workspace this rule is enabled for.

  - `workspace_name: string or null`

    Workspace display name. Populated when listing; null in the enable response.

- `next_page: string or null`

  Opaque cursor for the next page; null when there are no more results.

#### Example

```bash
curl https://api.anthropic.com/v1/organizations/federation_rules/$FEDERATION_RULE_ID/workspaces \
    -H 'anthropic-version: 2026-10-21' \
    -H "Authorization: Bearer $ANTHROPIC_API_KEY"
```

##### Response (200)

```json
{
  "data": [
    {
      "created_at": "2024-10-30T23:58:27.427722Z",
      "created_by_actor_id": "created_by_actor_id",
      "federation_rule_id": "federation_rule_id",
      "type": "federation_rule_workspace",
      "workspace_id": "workspace_id",
      "workspace_name": "workspace_name"
    }
  ],
  "next_page": "next_page"
}
```

### Remove Federation Rule Workspace

**DELETE** `/v1/organizations/federation_rules/{federation_rule_id}/workspaces/{workspace_id}`

**Requires an OAuth access token with the `org:admin` scope**, from `ant auth login --scope org:admin` or a workload identity federation rule; Admin API keys are not accepted. See [Manage WIF with the Admin API](https://platform.claude.com/docs/en/manage-claude/wif-admin-api?sdk=http).

Disable a federation rule for a workspace.

Idempotent; succeeds even if the enablement was already removed. With an
OAuth token, you can manage rules whose `oauth_scope` is
`workspace:developer` or `workspace:inference`. For other scopes, you may
need a Console session. See [Permissions and
constraints](https://platform.claude.com/docs/en/manage-claude/wif-admin-api?sdk=http#permissions-and-constraints).

#### Path parameters

- `federation_rule_id: string`

  ID of the federation rule.

- `workspace_id: string`

  ID of the workspace to disable for.

#### Headers

- `"anthropic-version": optional string`

  The version of the Claude API you want to use.

  Read more about versioning and our version history [here](https://platform.claude.com/docs/en/api/versioning?sdk=http).

- `"anthropic-beta": optional array of AnthropicBeta`

  Optional header to specify the beta version(s) you want to use.

  - `string`

  - `"computer-use-2024-10-22"`

  - `"computer-use-2025-01-24"`

  - `"output-128k-2025-02-19"`

  - `"mcp-client-2025-04-04"`

  - `"mcp-client-2025-11-20"`

  - `"dev-full-thinking-2025-05-14"`

  - `"interleaved-thinking-2025-05-14"`

  - `"code-execution-2025-05-22"`

  - `"context-1m-2025-08-07"`

  - `"context-management-2025-06-27"`

  - `"model-context-window-exceeded-2025-08-26"`

  - `"fast-mode-2026-02-01"`

  - `"output-300k-2026-03-24"`

  - `"user-profiles-2026-03-24"`

  - `"user-profiles-2026-08-18"`

  - `"user-profiles-2026-09-04"`

  - `"advisor-tool-2026-03-01"`

  - `"managed-agents-2026-04-01"`

  - `"dreaming-2026-04-21"`

  - `"thinking-token-count-2026-05-13"`

  - `"server-side-fallback-2026-06-01"`

  - `"server-side-fallback-2026-07-01"`

  - `"fallback-credit-2026-06-01"`

  - `"fallback-credit-2026-07-01"`

  - `"agent-memory-2026-07-22"`

  - `"mid-conversation-tool-changes-2026-07-01"`

  - `"compact-2026-01-12"`

  - `"computer-use-2025-11-24"`

  - `"mcp-tunnels-2026-06-22"`

  - `"structured-outputs-2025-11-13"`

  - `"task-budgets-2026-03-13"`

  - `"thinking-display-updates-2026-08-18"`

  - `"mid-conversation-output-config-2026-07-01"`

  - `"thinking-binding-controls-2026-08-01"`

  - `"mid-conversation-system-clear-at-2026-08-21"`

  - `"compact-2026-09-04"`

  - `"inline-tools-2026-09-15"`

  - `"mcp-client-2026-09-15"`

  - `"ce-plugins-2026-09-01"`

  - `"spend-limit-reads-2026-09-26"`

  - `"telemetry-destinations-2026-08-11"`

  - `"webhooks-2026-10-07"`

  - `"admin-user-sign-out-2026-10-08"`

  - `"message-threads-2026-08-12"`

  - `"analytics-usage-cost-2026-08-24"`

  - `"experimental-claude-tag-2026-10-21"`

  - `"admin-ip-allowlist-2026-10-22"`

  - `"ce-claude-code-managed-settings-2026-10-06"`

  - `"ce-connectors-2026-09-16"`

  - `"ce-project-tags-2026-10-09"`

  - `"efs-2026-10-01"`

  - `"google-managed-data-controls-2026-09-01"`

  - `"mcp-client-2026-11-21"`

  - `"platform-efs-attestation-2026-11-05"`

  - `"resumption-2026-10-08"`

  - `"thinking-display-titles-2026-12-01"`

  - `"user-profiles-billing-2026-10-01"`

#### Returns

- `type: "federation_rule_workspace_deleted"`

  default: federation_rule_workspace_deleted

- `federation_rule_id: string`

  Tagged ID of the federation rule.

- `workspace_id: string`

  Tagged ID of the workspace named in the delete request. Removal is idempotent.

#### Errors

Any method can also return the general [HTTP errors](https://platform.claude.com/docs/en/api/errors?sdk=http).

Each code below is the value of `error.details.error_code` in the response body.

- `sandbox_egress_restricted` (HTTP status 403)

  The request came from a Claude sandbox with restricted network access, which is not allowed to make this request. Send it from outside the sandbox, or from a sandbox with unrestricted network access.

#### Example

```bash
curl https://api.anthropic.com/v1/organizations/federation_rules/$FEDERATION_RULE_ID/workspaces/$WORKSPACE_ID \
    -X DELETE \
    -H 'anthropic-version: 2026-10-21' \
    -H "Authorization: Bearer $ANTHROPIC_API_KEY"
```

##### Response (200)

```json
{
  "federation_rule_id": "federation_rule_id",
  "type": "federation_rule_workspace_deleted",
  "workspace_id": "workspace_id"
}
```