---
title: Files
url: https://platform.claude.com/docs/en/api/beta/files
---

# Files

## Upload File

**POST** `/v1/files`

Upload File

### Headers

- `"anthropic-version": optional string`

  The version of the Claude API you want to use.

  Read more about versioning and our version history [here](https://platform.claude.com/docs/en/api/versioning?sdk=http).

- `"anthropic-beta": optional array of AnthropicBeta`

  Optional header to specify the beta version(s) you want to use.

  - `string`

  - `"computer-use-2024-10-22"`

  - `"computer-use-2025-01-24"`

  - `"output-128k-2025-02-19"`

  - `"mcp-client-2025-04-04"`

  - `"mcp-client-2025-11-20"`

  - `"dev-full-thinking-2025-05-14"`

  - `"interleaved-thinking-2025-05-14"`

  - `"code-execution-2025-05-22"`

  - `"context-1m-2025-08-07"`

  - `"context-management-2025-06-27"`

  - `"model-context-window-exceeded-2025-08-26"`

  - `"fast-mode-2026-02-01"`

  - `"output-300k-2026-03-24"`

  - `"user-profiles-2026-03-24"`

  - `"user-profiles-2026-08-18"`

  - `"user-profiles-2026-09-04"`

  - `"advisor-tool-2026-03-01"`

  - `"managed-agents-2026-04-01"`

  - `"dreaming-2026-04-21"`

  - `"thinking-token-count-2026-05-13"`

  - `"server-side-fallback-2026-06-01"`

  - `"server-side-fallback-2026-07-01"`

  - `"fallback-credit-2026-06-01"`

  - `"fallback-credit-2026-07-01"`

  - `"agent-memory-2026-07-22"`

  - `"mid-conversation-tool-changes-2026-07-01"`

  - `"compact-2026-01-12"`

  - `"computer-use-2025-11-24"`

  - `"mcp-tunnels-2026-06-22"`

  - `"structured-outputs-2025-11-13"`

  - `"task-budgets-2026-03-13"`

  - `"thinking-display-updates-2026-08-18"`

  - `"mid-conversation-output-config-2026-07-01"`

  - `"thinking-binding-controls-2026-08-01"`

  - `"mid-conversation-system-clear-at-2026-08-21"`

  - `"compact-2026-09-04"`

  - `"inline-tools-2026-09-15"`

  - `"mcp-client-2026-09-15"`

  - `"ce-plugins-2026-09-01"`

  - `"spend-limit-reads-2026-09-26"`

  - `"telemetry-destinations-2026-08-11"`

  - `"webhooks-2026-10-07"`

  - `"admin-user-sign-out-2026-10-08"`

  - `"message-threads-2026-08-12"`

  - `"analytics-usage-cost-2026-08-24"`

  - `"experimental-claude-tag-2026-10-21"`

  - `"admin-ip-allowlist-2026-10-22"`

  - `"ce-claude-code-managed-settings-2026-10-06"`

  - `"ce-connectors-2026-09-16"`

  - `"ce-project-tags-2026-10-09"`

  - `"efs-2026-10-01"`

  - `"google-managed-data-controls-2026-09-01"`

  - `"mcp-client-2026-11-21"`

  - `"platform-efs-attestation-2026-11-05"`

  - `"resumption-2026-10-08"`

  - `"thinking-display-titles-2026-12-01"`

  - `"user-profiles-billing-2026-10-01"`

- `"anthropic-workspace-id": optional string`

  Optional header to select the Workspace for this request. The value is a Workspace ID (for example, `wrkspc_011CZkZaBF1tNoB5wlCeusgy`).

  Only needed for credentials that can act on more than one Workspace. A credential that belongs to a specific Workspace may omit it; if sent, it must match that Workspace.

### Body parameters (form-data)

- `file: file`

  The file to upload. Only the final path component of the part's `filename` is kept; an absent or empty `filename` is replaced with `unnamed` plus the extension for the file's stored `mime_type`, when known.

  format: binary

- `expires_in_seconds: optional number`

  Seconds from upload until the file expires and its bytes become permanently unavailable. Must be between 3600 (one hour) and 7776000 (ninety days).

  minimum: 3600, maximum: 7776000

### Returns

- `BetaFileMetadata object`

  - `type: "file"`

    Object type.

    For files, this is always `"file"`.

  - `id: string`

    Unique object identifier.

    The format and length of IDs may change over time.

  - `created_at: string`

    RFC 3339 datetime string representing when the file was created.

    format: date-time

  - `filename: string`

    Original filename of the uploaded file.

    minLength: 1, maxLength: 500

  - `mime_type: string`

    MIME type of the file.

    minLength: 1, maxLength: 255

  - `size_bytes: number`

    Size of the file in bytes.

    minimum: 0

  - `downloadable: optional boolean`

    Whether the file can be downloaded.

    default: false

  - `expires_at: optional string or null`

    RFC 3339 datetime string representing when the file will expire and become unavailable for download. Null if the file does not expire. For files uploaded with `expires_in_seconds`, this is the upload time plus that value.

    format: date-time

  - `scope: optional BetaFileScope or null`

    The scope of this file, indicating the context in which it was created (e.g., a session).

    - `type: "session"`

      The type of scope (e.g., `"session"`).

    - `id: string`

      The ID of the scoping resource (e.g., the session ID).

### Errors

Any method can also return the general [HTTP errors](https://platform.claude.com/docs/en/api/errors?sdk=http).

Each code below is the value of `error.details.error_code` in the response body.

- `claude_code_key_creator_not_member` (HTTP status 400)

  The API key belongs to the Claude Code workspace, and the user who created it is no longer a member of the organization or of that workspace.

- `cmek_key_disabled` (HTTP status 400)

  The workspace's customer-managed encryption key is disabled or revoked. Re-enable the key, then retry.

- `cmek_key_network_blocked` (HTTP status 400)

  The key management service's network access controls blocked the request to the workspace's customer-managed encryption key. The key itself may be healthy.

- `organization_on_hold` (HTTP status 400)

  Anthropic has disabled the organization for trust and safety reasons. An organization disabled for any other reason, such as billing, does not get this code. `appeal_url`, when present, is where the organization can appeal.

- `storage_quota_exceeded` (HTTP status 400)

  The organization's file storage quota is exhausted. Delete files to free up space, then retry the upload.

### Example

```bash
curl https://api.anthropic.com/v1/files \
    -H 'Content-Type: multipart/form-data' \
    -H 'anthropic-version: 2026-10-21' \
    -H "Authorization: Bearer $ANTHROPIC_API_KEY" \
    -F 'file=@/path/to/file'
```

#### Response (200)

```json
{
  "id": "file_011CNha8iCJcU1wXNR6q4V8w",
  "created_at": "2025-04-15T18:37:24.100435Z",
  "filename": "document.pdf",
  "mime_type": "application/pdf",
  "size_bytes": 102400,
  "type": "file",
  "downloadable": false,
  "expires_at": "2025-05-15T18:37:24.100435Z",
  "scope": {
    "id": "id",
    "type": "session"
  }
}
```

### Example (Claude Platform on AWS)

```bash
curl https://aws-external-anthropic.$AWS_REGION.api.aws/v1/files \
    -H 'Content-Type: multipart/form-data' \
    -H 'anthropic-version: 2026-10-21' \
    -H "Authorization: Bearer $ANTHROPIC_AWS_API_KEY" \
    -H "anthropic-workspace-id: $ANTHROPIC_AWS_WORKSPACE_ID" \
    -F 'file=@/path/to/file'
```

### Example (Google Cloud, Anthropic managed)

```bash
curl https://claude.googleapis.com/v1/projects/$ANTHROPIC_GOOGLE_CLOUD_PROJECT/locations/global/workspaces/$ANTHROPIC_GOOGLE_CLOUD_WORKSPACE_ID/invoke/v1/files \
    -H 'Content-Type: multipart/form-data' \
    -H 'anthropic-version: 2026-10-21' \
    -H "Authorization: Bearer $(gcloud auth application-default print-access-token)" \
    -F 'file=@/path/to/file'
```

### Example (Microsoft Foundry)

```bash
curl https://$ANTHROPIC_FOUNDRY_RESOURCE.services.ai.azure.com/anthropic/v1/files \
    -H 'Content-Type: multipart/form-data' \
    -H 'anthropic-version: 2026-10-21' \
    -H "api-key: $ANTHROPIC_FOUNDRY_API_KEY" \
    -F 'file=@/path/to/file'
```

## List Files

**GET** `/v1/files`

List Files

### Query parameters

- `"ids[]": optional array of string`

  Restrict the result set to Files whose `id` is in this list. At most 100 entries (after de-duplication). Mutually exclusive with `page` and `limit`. When supplied, the response is always a single page (`next_page` is null). IDs that do not resolve to a visible File — including deleted Files — are silently omitted.

- `limit: optional number`

  Number of items to return per page.

  Defaults to `20`. Ranges from `1` to `1000`.

  default: 20, minimum: 1, maximum: 1000

- `page: optional string`

  Opaque page cursor returned in a prior list response's `next_page`. Prefixed `page_`.

- `scope_id: optional string`

  Filter by scope ID. Only returns files associated with the specified scope (e.g., a session ID).

### Headers

- `"anthropic-version": optional string`

  The version of the Claude API you want to use.

  Read more about versioning and our version history [here](https://platform.claude.com/docs/en/api/versioning?sdk=http).

- `"anthropic-beta": optional array of AnthropicBeta`

  Optional header to specify the beta version(s) you want to use.

  - `string`

  - `"computer-use-2024-10-22"`

  - `"computer-use-2025-01-24"`

  - `"output-128k-2025-02-19"`

  - `"mcp-client-2025-04-04"`

  - `"mcp-client-2025-11-20"`

  - `"dev-full-thinking-2025-05-14"`

  - `"interleaved-thinking-2025-05-14"`

  - `"code-execution-2025-05-22"`

  - `"context-1m-2025-08-07"`

  - `"context-management-2025-06-27"`

  - `"model-context-window-exceeded-2025-08-26"`

  - `"fast-mode-2026-02-01"`

  - `"output-300k-2026-03-24"`

  - `"user-profiles-2026-03-24"`

  - `"user-profiles-2026-08-18"`

  - `"user-profiles-2026-09-04"`

  - `"advisor-tool-2026-03-01"`

  - `"managed-agents-2026-04-01"`

  - `"dreaming-2026-04-21"`

  - `"thinking-token-count-2026-05-13"`

  - `"server-side-fallback-2026-06-01"`

  - `"server-side-fallback-2026-07-01"`

  - `"fallback-credit-2026-06-01"`

  - `"fallback-credit-2026-07-01"`

  - `"agent-memory-2026-07-22"`

  - `"mid-conversation-tool-changes-2026-07-01"`

  - `"compact-2026-01-12"`

  - `"computer-use-2025-11-24"`

  - `"mcp-tunnels-2026-06-22"`

  - `"structured-outputs-2025-11-13"`

  - `"task-budgets-2026-03-13"`

  - `"thinking-display-updates-2026-08-18"`

  - `"mid-conversation-output-config-2026-07-01"`

  - `"thinking-binding-controls-2026-08-01"`

  - `"mid-conversation-system-clear-at-2026-08-21"`

  - `"compact-2026-09-04"`

  - `"inline-tools-2026-09-15"`

  - `"mcp-client-2026-09-15"`

  - `"ce-plugins-2026-09-01"`

  - `"spend-limit-reads-2026-09-26"`

  - `"telemetry-destinations-2026-08-11"`

  - `"webhooks-2026-10-07"`

  - `"admin-user-sign-out-2026-10-08"`

  - `"message-threads-2026-08-12"`

  - `"analytics-usage-cost-2026-08-24"`

  - `"experimental-claude-tag-2026-10-21"`

  - `"admin-ip-allowlist-2026-10-22"`

  - `"ce-claude-code-managed-settings-2026-10-06"`

  - `"ce-connectors-2026-09-16"`

  - `"ce-project-tags-2026-10-09"`

  - `"efs-2026-10-01"`

  - `"google-managed-data-controls-2026-09-01"`

  - `"mcp-client-2026-11-21"`

  - `"platform-efs-attestation-2026-11-05"`

  - `"resumption-2026-10-08"`

  - `"thinking-display-titles-2026-12-01"`

  - `"user-profiles-billing-2026-10-01"`

- `"anthropic-workspace-id": optional string`

  Optional header to select the Workspace for this request. The value is a Workspace ID (for example, `wrkspc_011CZkZaBF1tNoB5wlCeusgy`).

  Only needed for credentials that can act on more than one Workspace. A credential that belongs to a specific Workspace may omit it; if sent, it must match that Workspace.

### Returns

- `data: array of BetaFileMetadata`

  List of file metadata objects.

  - `type: "file"`

    Object type.

    For files, this is always `"file"`.

  - `id: string`

    Unique object identifier.

    The format and length of IDs may change over time.

  - `created_at: string`

    RFC 3339 datetime string representing when the file was created.

    format: date-time

  - `filename: string`

    Original filename of the uploaded file.

    minLength: 1, maxLength: 500

  - `mime_type: string`

    MIME type of the file.

    minLength: 1, maxLength: 255

  - `size_bytes: number`

    Size of the file in bytes.

    minimum: 0

  - `downloadable: optional boolean`

    Whether the file can be downloaded.

    default: false

  - `expires_at: optional string or null`

    RFC 3339 datetime string representing when the file will expire and become unavailable for download. Null if the file does not expire. For files uploaded with `expires_in_seconds`, this is the upload time plus that value.

    format: date-time

  - `scope: optional BetaFileScope or null`

    The scope of this file, indicating the context in which it was created (e.g., a session).

    - `type: "session"`

      The type of scope (e.g., `"session"`).

    - `id: string`

      The ID of the scoping resource (e.g., the session ID).

- `next_page: optional string or null`

  Opaque cursor for the next page. Supply as `?page=` to fetch the next page; null when there are no more results.

### Errors

Any method can also return the general [HTTP errors](https://platform.claude.com/docs/en/api/errors?sdk=http).

Each code below is the value of `error.details.error_code` in the response body.

- `claude_code_key_creator_not_member` (HTTP status 400)

  The API key belongs to the Claude Code workspace, and the user who created it is no longer a member of the organization or of that workspace.

- `cmek_key_disabled` (HTTP status 400)

  The workspace's customer-managed encryption key is disabled or revoked. Re-enable the key, then retry.

- `cmek_key_network_blocked` (HTTP status 400)

  The key management service's network access controls blocked the request to the workspace's customer-managed encryption key. The key itself may be healthy.

- `organization_on_hold` (HTTP status 400)

  Anthropic has disabled the organization for trust and safety reasons. An organization disabled for any other reason, such as billing, does not get this code. `appeal_url`, when present, is where the organization can appeal.

### Example

```bash
curl https://api.anthropic.com/v1/files \
    -H 'anthropic-version: 2026-10-21' \
    -H "Authorization: Bearer $ANTHROPIC_API_KEY"
```

#### Response (200)

```json
{
  "data": [
    {
      "id": "file_011CNha8iCJcU1wXNR6q4V8w",
      "created_at": "2025-04-15T18:37:24.100435Z",
      "filename": "document.pdf",
      "mime_type": "application/pdf",
      "size_bytes": 102400,
      "type": "file",
      "downloadable": false,
      "expires_at": "2025-05-15T18:37:24.100435Z",
      "scope": {
        "id": "id",
        "type": "session"
      }
    }
  ],
  "next_page": "next_page"
}
```

### Example (Claude Platform on AWS)

```bash
curl https://aws-external-anthropic.$AWS_REGION.api.aws/v1/files \
    -H 'anthropic-version: 2026-10-21' \
    --aws-sigv4 "aws:amz:$AWS_REGION:aws-external-anthropic" \
    --user "$AWS_ACCESS_KEY_ID:$AWS_SECRET_ACCESS_KEY" \
    -H "x-amz-security-token: $AWS_SESSION_TOKEN" \
    -H "anthropic-workspace-id: $ANTHROPIC_AWS_WORKSPACE_ID"
```

### Example (Google Cloud, Anthropic managed)

```bash
curl https://claude.googleapis.com/v1/projects/$ANTHROPIC_GOOGLE_CLOUD_PROJECT/locations/global/workspaces/$ANTHROPIC_GOOGLE_CLOUD_WORKSPACE_ID/invoke/v1/files \
    -H 'anthropic-version: 2026-10-21' \
    -H "Authorization: Bearer $(gcloud auth application-default print-access-token)"
```

### Example (Microsoft Foundry)

```bash
curl https://$ANTHROPIC_FOUNDRY_RESOURCE.services.ai.azure.com/anthropic/v1/files \
    -H 'anthropic-version: 2026-10-21' \
    -H "api-key: $ANTHROPIC_FOUNDRY_API_KEY"
```

## Download File

**GET** `/v1/files/{file_id}/content`

Download File

### Path parameters

- `file_id: string`

  ID of the File.

### Headers

- `"anthropic-version": optional string`

  The version of the Claude API you want to use.

  Read more about versioning and our version history [here](https://platform.claude.com/docs/en/api/versioning?sdk=http).

- `"anthropic-beta": optional array of AnthropicBeta`

  Optional header to specify the beta version(s) you want to use.

  - `string`

  - `"computer-use-2024-10-22"`

  - `"computer-use-2025-01-24"`

  - `"output-128k-2025-02-19"`

  - `"mcp-client-2025-04-04"`

  - `"mcp-client-2025-11-20"`

  - `"dev-full-thinking-2025-05-14"`

  - `"interleaved-thinking-2025-05-14"`

  - `"code-execution-2025-05-22"`

  - `"context-1m-2025-08-07"`

  - `"context-management-2025-06-27"`

  - `"model-context-window-exceeded-2025-08-26"`

  - `"fast-mode-2026-02-01"`

  - `"output-300k-2026-03-24"`

  - `"user-profiles-2026-03-24"`

  - `"user-profiles-2026-08-18"`

  - `"user-profiles-2026-09-04"`

  - `"advisor-tool-2026-03-01"`

  - `"managed-agents-2026-04-01"`

  - `"dreaming-2026-04-21"`

  - `"thinking-token-count-2026-05-13"`

  - `"server-side-fallback-2026-06-01"`

  - `"server-side-fallback-2026-07-01"`

  - `"fallback-credit-2026-06-01"`

  - `"fallback-credit-2026-07-01"`

  - `"agent-memory-2026-07-22"`

  - `"mid-conversation-tool-changes-2026-07-01"`

  - `"compact-2026-01-12"`

  - `"computer-use-2025-11-24"`

  - `"mcp-tunnels-2026-06-22"`

  - `"structured-outputs-2025-11-13"`

  - `"task-budgets-2026-03-13"`

  - `"thinking-display-updates-2026-08-18"`

  - `"mid-conversation-output-config-2026-07-01"`

  - `"thinking-binding-controls-2026-08-01"`

  - `"mid-conversation-system-clear-at-2026-08-21"`

  - `"compact-2026-09-04"`

  - `"inline-tools-2026-09-15"`

  - `"mcp-client-2026-09-15"`

  - `"ce-plugins-2026-09-01"`

  - `"spend-limit-reads-2026-09-26"`

  - `"telemetry-destinations-2026-08-11"`

  - `"webhooks-2026-10-07"`

  - `"admin-user-sign-out-2026-10-08"`

  - `"message-threads-2026-08-12"`

  - `"analytics-usage-cost-2026-08-24"`

  - `"experimental-claude-tag-2026-10-21"`

  - `"admin-ip-allowlist-2026-10-22"`

  - `"ce-claude-code-managed-settings-2026-10-06"`

  - `"ce-connectors-2026-09-16"`

  - `"ce-project-tags-2026-10-09"`

  - `"efs-2026-10-01"`

  - `"google-managed-data-controls-2026-09-01"`

  - `"mcp-client-2026-11-21"`

  - `"platform-efs-attestation-2026-11-05"`

  - `"resumption-2026-10-08"`

  - `"thinking-display-titles-2026-12-01"`

  - `"user-profiles-billing-2026-10-01"`

- `"anthropic-workspace-id": optional string`

  Optional header to select the Workspace for this request. The value is a Workspace ID (for example, `wrkspc_011CZkZaBF1tNoB5wlCeusgy`).

  Only needed for credentials that can act on more than one Workspace. A credential that belongs to a specific Workspace may omit it; if sent, it must match that Workspace.

### Errors

Any method can also return the general [HTTP errors](https://platform.claude.com/docs/en/api/errors?sdk=http).

Each code below is the value of `error.details.error_code` in the response body.

- `claude_code_key_creator_not_member` (HTTP status 400)

  The API key belongs to the Claude Code workspace, and the user who created it is no longer a member of the organization or of that workspace.

- `cmek_key_disabled` (HTTP status 400)

  The workspace's customer-managed encryption key is disabled or revoked. Re-enable the key, then retry.

- `cmek_key_network_blocked` (HTTP status 400)

  The key management service's network access controls blocked the request to the workspace's customer-managed encryption key. The key itself may be healthy.

- `file_not_downloadable` (HTTP status 400)

  The file has `downloadable: false`. Only files generated by a tool, such as the code execution tool, can be downloaded.

- `organization_on_hold` (HTTP status 400)

  Anthropic has disabled the organization for trust and safety reasons. An organization disabled for any other reason, such as billing, does not get this code. `appeal_url`, when present, is where the organization can appeal.

- `file_expired` (HTTP status 404)

  The file's `expires_at` has passed, so its content is no longer available.

### Example

```bash
curl https://api.anthropic.com/v1/files/$FILE_ID/content \
    -H 'anthropic-version: 2026-10-21' \
    -H "Authorization: Bearer $ANTHROPIC_API_KEY"
```

### Example (Claude Platform on AWS)

```bash
curl https://aws-external-anthropic.$AWS_REGION.api.aws/v1/files/$FILE_ID/content \
    -H 'anthropic-version: 2026-10-21' \
    --aws-sigv4 "aws:amz:$AWS_REGION:aws-external-anthropic" \
    --user "$AWS_ACCESS_KEY_ID:$AWS_SECRET_ACCESS_KEY" \
    -H "x-amz-security-token: $AWS_SESSION_TOKEN" \
    -H "anthropic-workspace-id: $ANTHROPIC_AWS_WORKSPACE_ID"
```

### Example (Google Cloud, Anthropic managed)

```bash
curl https://claude.googleapis.com/v1/projects/$ANTHROPIC_GOOGLE_CLOUD_PROJECT/locations/global/workspaces/$ANTHROPIC_GOOGLE_CLOUD_WORKSPACE_ID/invoke/v1/files/$FILE_ID/content \
    -H 'anthropic-version: 2026-10-21' \
    -H "Authorization: Bearer $(gcloud auth application-default print-access-token)"
```

### Example (Microsoft Foundry)

```bash
curl https://$ANTHROPIC_FOUNDRY_RESOURCE.services.ai.azure.com/anthropic/v1/files/$FILE_ID/content \
    -H 'anthropic-version: 2026-10-21' \
    -H "api-key: $ANTHROPIC_FOUNDRY_API_KEY"
```

## Get File Metadata

**GET** `/v1/files/{file_id}`

Get File Metadata

### Path parameters

- `file_id: string`

  ID of the File.

### Headers

- `"anthropic-version": optional string`

  The version of the Claude API you want to use.

  Read more about versioning and our version history [here](https://platform.claude.com/docs/en/api/versioning?sdk=http).

- `"anthropic-beta": optional array of AnthropicBeta`

  Optional header to specify the beta version(s) you want to use.

  - `string`

  - `"computer-use-2024-10-22"`

  - `"computer-use-2025-01-24"`

  - `"output-128k-2025-02-19"`

  - `"mcp-client-2025-04-04"`

  - `"mcp-client-2025-11-20"`

  - `"dev-full-thinking-2025-05-14"`

  - `"interleaved-thinking-2025-05-14"`

  - `"code-execution-2025-05-22"`

  - `"context-1m-2025-08-07"`

  - `"context-management-2025-06-27"`

  - `"model-context-window-exceeded-2025-08-26"`

  - `"fast-mode-2026-02-01"`

  - `"output-300k-2026-03-24"`

  - `"user-profiles-2026-03-24"`

  - `"user-profiles-2026-08-18"`

  - `"user-profiles-2026-09-04"`

  - `"advisor-tool-2026-03-01"`

  - `"managed-agents-2026-04-01"`

  - `"dreaming-2026-04-21"`

  - `"thinking-token-count-2026-05-13"`

  - `"server-side-fallback-2026-06-01"`

  - `"server-side-fallback-2026-07-01"`

  - `"fallback-credit-2026-06-01"`

  - `"fallback-credit-2026-07-01"`

  - `"agent-memory-2026-07-22"`

  - `"mid-conversation-tool-changes-2026-07-01"`

  - `"compact-2026-01-12"`

  - `"computer-use-2025-11-24"`

  - `"mcp-tunnels-2026-06-22"`

  - `"structured-outputs-2025-11-13"`

  - `"task-budgets-2026-03-13"`

  - `"thinking-display-updates-2026-08-18"`

  - `"mid-conversation-output-config-2026-07-01"`

  - `"thinking-binding-controls-2026-08-01"`

  - `"mid-conversation-system-clear-at-2026-08-21"`

  - `"compact-2026-09-04"`

  - `"inline-tools-2026-09-15"`

  - `"mcp-client-2026-09-15"`

  - `"ce-plugins-2026-09-01"`

  - `"spend-limit-reads-2026-09-26"`

  - `"telemetry-destinations-2026-08-11"`

  - `"webhooks-2026-10-07"`

  - `"admin-user-sign-out-2026-10-08"`

  - `"message-threads-2026-08-12"`

  - `"analytics-usage-cost-2026-08-24"`

  - `"experimental-claude-tag-2026-10-21"`

  - `"admin-ip-allowlist-2026-10-22"`

  - `"ce-claude-code-managed-settings-2026-10-06"`

  - `"ce-connectors-2026-09-16"`

  - `"ce-project-tags-2026-10-09"`

  - `"efs-2026-10-01"`

  - `"google-managed-data-controls-2026-09-01"`

  - `"mcp-client-2026-11-21"`

  - `"platform-efs-attestation-2026-11-05"`

  - `"resumption-2026-10-08"`

  - `"thinking-display-titles-2026-12-01"`

  - `"user-profiles-billing-2026-10-01"`

- `"anthropic-workspace-id": optional string`

  Optional header to select the Workspace for this request. The value is a Workspace ID (for example, `wrkspc_011CZkZaBF1tNoB5wlCeusgy`).

  Only needed for credentials that can act on more than one Workspace. A credential that belongs to a specific Workspace may omit it; if sent, it must match that Workspace.

### Returns

- `BetaFileMetadata object`

  - `type: "file"`

    Object type.

    For files, this is always `"file"`.

  - `id: string`

    Unique object identifier.

    The format and length of IDs may change over time.

  - `created_at: string`

    RFC 3339 datetime string representing when the file was created.

    format: date-time

  - `filename: string`

    Original filename of the uploaded file.

    minLength: 1, maxLength: 500

  - `mime_type: string`

    MIME type of the file.

    minLength: 1, maxLength: 255

  - `size_bytes: number`

    Size of the file in bytes.

    minimum: 0

  - `downloadable: optional boolean`

    Whether the file can be downloaded.

    default: false

  - `expires_at: optional string or null`

    RFC 3339 datetime string representing when the file will expire and become unavailable for download. Null if the file does not expire. For files uploaded with `expires_in_seconds`, this is the upload time plus that value.

    format: date-time

  - `scope: optional BetaFileScope or null`

    The scope of this file, indicating the context in which it was created (e.g., a session).

    - `type: "session"`

      The type of scope (e.g., `"session"`).

    - `id: string`

      The ID of the scoping resource (e.g., the session ID).

### Errors

Any method can also return the general [HTTP errors](https://platform.claude.com/docs/en/api/errors?sdk=http).

Each code below is the value of `error.details.error_code` in the response body.

- `claude_code_key_creator_not_member` (HTTP status 400)

  The API key belongs to the Claude Code workspace, and the user who created it is no longer a member of the organization or of that workspace.

- `cmek_key_disabled` (HTTP status 400)

  The workspace's customer-managed encryption key is disabled or revoked. Re-enable the key, then retry.

- `cmek_key_network_blocked` (HTTP status 400)

  The key management service's network access controls blocked the request to the workspace's customer-managed encryption key. The key itself may be healthy.

- `organization_on_hold` (HTTP status 400)

  Anthropic has disabled the organization for trust and safety reasons. An organization disabled for any other reason, such as billing, does not get this code. `appeal_url`, when present, is where the organization can appeal.

### Example

```bash
curl https://api.anthropic.com/v1/files/$FILE_ID \
    -H 'anthropic-version: 2026-10-21' \
    -H "Authorization: Bearer $ANTHROPIC_API_KEY"
```

#### Response (200)

```json
{
  "id": "file_011CNha8iCJcU1wXNR6q4V8w",
  "created_at": "2025-04-15T18:37:24.100435Z",
  "filename": "document.pdf",
  "mime_type": "application/pdf",
  "size_bytes": 102400,
  "type": "file",
  "downloadable": false,
  "expires_at": "2025-05-15T18:37:24.100435Z",
  "scope": {
    "id": "id",
    "type": "session"
  }
}
```

### Example (Claude Platform on AWS)

```bash
curl https://aws-external-anthropic.$AWS_REGION.api.aws/v1/files/$FILE_ID \
    -H 'anthropic-version: 2026-10-21' \
    --aws-sigv4 "aws:amz:$AWS_REGION:aws-external-anthropic" \
    --user "$AWS_ACCESS_KEY_ID:$AWS_SECRET_ACCESS_KEY" \
    -H "x-amz-security-token: $AWS_SESSION_TOKEN" \
    -H "anthropic-workspace-id: $ANTHROPIC_AWS_WORKSPACE_ID"
```

### Example (Google Cloud, Anthropic managed)

```bash
curl https://claude.googleapis.com/v1/projects/$ANTHROPIC_GOOGLE_CLOUD_PROJECT/locations/global/workspaces/$ANTHROPIC_GOOGLE_CLOUD_WORKSPACE_ID/invoke/v1/files/$FILE_ID \
    -H 'anthropic-version: 2026-10-21' \
    -H "Authorization: Bearer $(gcloud auth application-default print-access-token)"
```

### Example (Microsoft Foundry)

```bash
curl https://$ANTHROPIC_FOUNDRY_RESOURCE.services.ai.azure.com/anthropic/v1/files/$FILE_ID \
    -H 'anthropic-version: 2026-10-21' \
    -H "api-key: $ANTHROPIC_FOUNDRY_API_KEY"
```

## Delete File

**DELETE** `/v1/files/{file_id}`

Delete File

### Path parameters

- `file_id: string`

  ID of the File.

### Headers

- `"anthropic-version": optional string`

  The version of the Claude API you want to use.

  Read more about versioning and our version history [here](https://platform.claude.com/docs/en/api/versioning?sdk=http).

- `"anthropic-beta": optional array of AnthropicBeta`

  Optional header to specify the beta version(s) you want to use.

  - `string`

  - `"computer-use-2024-10-22"`

  - `"computer-use-2025-01-24"`

  - `"output-128k-2025-02-19"`

  - `"mcp-client-2025-04-04"`

  - `"mcp-client-2025-11-20"`

  - `"dev-full-thinking-2025-05-14"`

  - `"interleaved-thinking-2025-05-14"`

  - `"code-execution-2025-05-22"`

  - `"context-1m-2025-08-07"`

  - `"context-management-2025-06-27"`

  - `"model-context-window-exceeded-2025-08-26"`

  - `"fast-mode-2026-02-01"`

  - `"output-300k-2026-03-24"`

  - `"user-profiles-2026-03-24"`

  - `"user-profiles-2026-08-18"`

  - `"user-profiles-2026-09-04"`

  - `"advisor-tool-2026-03-01"`

  - `"managed-agents-2026-04-01"`

  - `"dreaming-2026-04-21"`

  - `"thinking-token-count-2026-05-13"`

  - `"server-side-fallback-2026-06-01"`

  - `"server-side-fallback-2026-07-01"`

  - `"fallback-credit-2026-06-01"`

  - `"fallback-credit-2026-07-01"`

  - `"agent-memory-2026-07-22"`

  - `"mid-conversation-tool-changes-2026-07-01"`

  - `"compact-2026-01-12"`

  - `"computer-use-2025-11-24"`

  - `"mcp-tunnels-2026-06-22"`

  - `"structured-outputs-2025-11-13"`

  - `"task-budgets-2026-03-13"`

  - `"thinking-display-updates-2026-08-18"`

  - `"mid-conversation-output-config-2026-07-01"`

  - `"thinking-binding-controls-2026-08-01"`

  - `"mid-conversation-system-clear-at-2026-08-21"`

  - `"compact-2026-09-04"`

  - `"inline-tools-2026-09-15"`

  - `"mcp-client-2026-09-15"`

  - `"ce-plugins-2026-09-01"`

  - `"spend-limit-reads-2026-09-26"`

  - `"telemetry-destinations-2026-08-11"`

  - `"webhooks-2026-10-07"`

  - `"admin-user-sign-out-2026-10-08"`

  - `"message-threads-2026-08-12"`

  - `"analytics-usage-cost-2026-08-24"`

  - `"experimental-claude-tag-2026-10-21"`

  - `"admin-ip-allowlist-2026-10-22"`

  - `"ce-claude-code-managed-settings-2026-10-06"`

  - `"ce-connectors-2026-09-16"`

  - `"ce-project-tags-2026-10-09"`

  - `"efs-2026-10-01"`

  - `"google-managed-data-controls-2026-09-01"`

  - `"mcp-client-2026-11-21"`

  - `"platform-efs-attestation-2026-11-05"`

  - `"resumption-2026-10-08"`

  - `"thinking-display-titles-2026-12-01"`

  - `"user-profiles-billing-2026-10-01"`

- `"anthropic-workspace-id": optional string`

  Optional header to select the Workspace for this request. The value is a Workspace ID (for example, `wrkspc_011CZkZaBF1tNoB5wlCeusgy`).

  Only needed for credentials that can act on more than one Workspace. A credential that belongs to a specific Workspace may omit it; if sent, it must match that Workspace.

### Returns

- `BetaDeletedFile object`

  - `type: optional "file_deleted"`

    Deleted object type.

    For file deletion, this is always `"file_deleted"`.

    default: file_deleted

  - `id: string`

    ID of the deleted file.

### Errors

Any method can also return the general [HTTP errors](https://platform.claude.com/docs/en/api/errors?sdk=http).

Each code below is the value of `error.details.error_code` in the response body.

- `claude_code_key_creator_not_member` (HTTP status 400)

  The API key belongs to the Claude Code workspace, and the user who created it is no longer a member of the organization or of that workspace.

- `cmek_key_disabled` (HTTP status 400)

  The workspace's customer-managed encryption key is disabled or revoked. Re-enable the key, then retry.

- `cmek_key_network_blocked` (HTTP status 400)

  The key management service's network access controls blocked the request to the workspace's customer-managed encryption key. The key itself may be healthy.

- `organization_on_hold` (HTTP status 400)

  Anthropic has disabled the organization for trust and safety reasons. An organization disabled for any other reason, such as billing, does not get this code. `appeal_url`, when present, is where the organization can appeal.

### Example

```bash
curl https://api.anthropic.com/v1/files/$FILE_ID \
    -X DELETE \
    -H 'anthropic-version: 2026-10-21' \
    -H "Authorization: Bearer $ANTHROPIC_API_KEY"
```

#### Response (200)

```json
{
  "id": "file_011CNha8iCJcU1wXNR6q4V8w",
  "type": "file_deleted"
}
```

### Example (Claude Platform on AWS)

```bash
curl https://aws-external-anthropic.$AWS_REGION.api.aws/v1/files/$FILE_ID \
    -X DELETE \
    -H 'anthropic-version: 2026-10-21' \
    --aws-sigv4 "aws:amz:$AWS_REGION:aws-external-anthropic" \
    --user "$AWS_ACCESS_KEY_ID:$AWS_SECRET_ACCESS_KEY" \
    -H "x-amz-security-token: $AWS_SESSION_TOKEN" \
    -H "anthropic-workspace-id: $ANTHROPIC_AWS_WORKSPACE_ID"
```

### Example (Google Cloud, Anthropic managed)

```bash
curl https://claude.googleapis.com/v1/projects/$ANTHROPIC_GOOGLE_CLOUD_PROJECT/locations/global/workspaces/$ANTHROPIC_GOOGLE_CLOUD_WORKSPACE_ID/invoke/v1/files/$FILE_ID \
    -X DELETE \
    -H 'anthropic-version: 2026-10-21' \
    -H "Authorization: Bearer $(gcloud auth application-default print-access-token)"
```

### Example (Microsoft Foundry)

```bash
curl https://$ANTHROPIC_FOUNDRY_RESOURCE.services.ai.azure.com/anthropic/v1/files/$FILE_ID \
    -X DELETE \
    -H 'anthropic-version: 2026-10-21' \
    -H "api-key: $ANTHROPIC_FOUNDRY_API_KEY"
```

## Domain types

### Beta Deleted File

- `BetaDeletedFile object`

  - `type: optional "file_deleted"`

    Deleted object type.

    For file deletion, this is always `"file_deleted"`.

    default: file_deleted

  - `id: string`

    ID of the deleted file.

### Beta File Metadata

- `BetaFileMetadata object`

  - `type: "file"`

    Object type.

    For files, this is always `"file"`.

  - `id: string`

    Unique object identifier.

    The format and length of IDs may change over time.

  - `created_at: string`

    RFC 3339 datetime string representing when the file was created.

    format: date-time

  - `filename: string`

    Original filename of the uploaded file.

    minLength: 1, maxLength: 500

  - `mime_type: string`

    MIME type of the file.

    minLength: 1, maxLength: 255

  - `size_bytes: number`

    Size of the file in bytes.

    minimum: 0

  - `downloadable: optional boolean`

    Whether the file can be downloaded.

    default: false

  - `expires_at: optional string or null`

    RFC 3339 datetime string representing when the file will expire and become unavailable for download. Null if the file does not expire. For files uploaded with `expires_in_seconds`, this is the upload time plus that value.

    format: date-time

  - `scope: optional BetaFileScope or null`

    The scope of this file, indicating the context in which it was created (e.g., a session).

    - `type: "session"`

      The type of scope (e.g., `"session"`).

    - `id: string`

      The ID of the scoping resource (e.g., the session ID).

### Beta File Scope

- `BetaFileScope object`

  - `type: "session"`

    The type of scope (e.g., `"session"`).

  - `id: string`

    The ID of the scoping resource (e.g., the session ID).