---
title: Get a Dream
url: https://platform.claude.com/docs/en/api/beta/dreams/retrieve
---

# Get a Dream

**GET** `/v1/dreams/{dream_id}`

Get a dream by ID to check its status, output memory store, and token usage.

Archived dreams are returned too.

See the [Dreams guide](https://platform.claude.com/docs/en/managed-agents/dreams?sdk=http#track-progress) for how to poll a dream and what each status means.

## Path parameters

- `dream_id: string`

  The ID of the dream to get (`drm_...`).

## Headers

- `"anthropic-version": optional string`

  The version of the Claude API you want to use.

  Read more about versioning and our version history [here](https://platform.claude.com/docs/en/api/versioning?sdk=http).

- `"anthropic-beta": optional array of AnthropicBeta`

  This endpoint is in beta: requests must send `dreaming-2026-04-21` in this header.

  - `string`

  - `"computer-use-2024-10-22"`

  - `"computer-use-2025-01-24"`

  - `"output-128k-2025-02-19"`

  - `"mcp-client-2025-04-04"`

  - `"mcp-client-2025-11-20"`

  - `"dev-full-thinking-2025-05-14"`

  - `"interleaved-thinking-2025-05-14"`

  - `"code-execution-2025-05-22"`

  - `"context-1m-2025-08-07"`

  - `"context-management-2025-06-27"`

  - `"model-context-window-exceeded-2025-08-26"`

  - `"fast-mode-2026-02-01"`

  - `"output-300k-2026-03-24"`

  - `"user-profiles-2026-03-24"`

  - `"user-profiles-2026-08-18"`

  - `"user-profiles-2026-09-04"`

  - `"advisor-tool-2026-03-01"`

  - `"managed-agents-2026-04-01"`

  - `"dreaming-2026-04-21"`

  - `"thinking-token-count-2026-05-13"`

  - `"server-side-fallback-2026-06-01"`

  - `"server-side-fallback-2026-07-01"`

  - `"fallback-credit-2026-06-01"`

  - `"fallback-credit-2026-07-01"`

  - `"agent-memory-2026-07-22"`

  - `"mid-conversation-tool-changes-2026-07-01"`

  - `"compact-2026-01-12"`

  - `"computer-use-2025-11-24"`

  - `"mcp-tunnels-2026-06-22"`

  - `"structured-outputs-2025-11-13"`

  - `"task-budgets-2026-03-13"`

  - `"thinking-display-updates-2026-08-18"`

  - `"mid-conversation-output-config-2026-07-01"`

  - `"thinking-binding-controls-2026-08-01"`

  - `"mid-conversation-system-clear-at-2026-08-21"`

  - `"compact-2026-09-04"`

  - `"inline-tools-2026-09-15"`

  - `"mcp-client-2026-09-15"`

  - `"ce-plugins-2026-09-01"`

  - `"spend-limit-reads-2026-09-26"`

  - `"telemetry-destinations-2026-08-11"`

  - `"webhooks-2026-10-07"`

  - `"admin-user-sign-out-2026-10-08"`

  - `"message-threads-2026-08-12"`

  - `"analytics-usage-cost-2026-08-24"`

  - `"experimental-claude-tag-2026-10-21"`

  - `"admin-ip-allowlist-2026-10-22"`

  - `"ce-claude-code-managed-settings-2026-10-06"`

  - `"ce-connectors-2026-09-16"`

  - `"ce-project-tags-2026-10-09"`

  - `"efs-2026-10-01"`

  - `"google-managed-data-controls-2026-09-01"`

  - `"mcp-client-2026-11-21"`

  - `"platform-efs-attestation-2026-11-05"`

  - `"resumption-2026-10-08"`

  - `"thinking-display-titles-2026-12-01"`

  - `"user-profiles-billing-2026-10-01"`

- `"anthropic-workspace-id": optional string`

  Optional header to select the Workspace for this request. The value is a Workspace ID (for example, `wrkspc_011CZkZaBF1tNoB5wlCeusgy`).

  Only needed for credentials that can act on more than one Workspace. A credential that belongs to a specific Workspace may omit it; if sent, it must match that Workspace.

## Returns

- `BetaDream object`

  An asynchronous job that reads a memory store and past sessions, then writes a reorganized version of that memory store.

  By default the dream writes its result to a new memory store and doesn't change the input memory store. With `output_behavior` set to `update_existing`, it writes its result into the input memory store instead.

  The Dreams API is in research preview: the request and response shapes are volatile and may change without the deprecation period that applies to stable endpoints.

  See the [Dreams guide](https://platform.claude.com/docs/en/managed-agents/dreams?sdk=http#how-it-works) for what a dream reads and produces.

  - `type: "dream"`

  - `id: string`

    The unique ID of the dream (`drm_...`).

  - `archived_at: string or null`

    When the dream was archived, in RFC 3339, or `null` if it hasn't been archived.

    format: date-time

  - `created_at: string`

    When the dream was created, in RFC 3339.

    Lists of dreams are sorted by this time, newest first.

    format: date-time

  - `ended_at: string or null`

    When the dream reached `completed`, `failed`, or `canceled`, in RFC 3339, or `null` if it is still `pending` or `running`.

    format: date-time

  - `error: BetaDreamErrorObject or null`

    Why the dream failed, or `null` if `status` isn't `failed`.

    - `type: string`

      A code for why the dream failed, such as `timeout` or `internal_error`.

      The [Dreams guide](https://platform.claude.com/docs/en/managed-agents/dreams?sdk=http#errors) lists common error codes and when they occur.

    - `message: string`

      A human-readable explanation of why the dream failed.

  - `inputs: array of BetaDreamInput`

    The sources that the dream reads, from the request that created it.

    - `BetaDreamMemoryStoreInput object`

      The memory store that a dream reads, given as an entry in `inputs`.

      With `output_behavior` set to `update_existing`, the dream writes its result into this memory store. Otherwise the dream doesn't change it.

      - `type: "memory_store"`

      - `memory_store_id: string`

        The ID of the memory store for the dream to read (`memstore_...`).

        The memory store must be in the same workspace as the dream and must not be archived.

        minLength: 1

    - `BetaDreamSessionsInput object`

      The sessions that a dream reads, given as an entry in `inputs`.

      - `type: "sessions"`

      - `session_ids: array of string`

        The IDs of the sessions whose transcripts the dream reads (`sesn_...`).

        Give 1 to 100 IDs, with no duplicates. Each session must be in the same workspace as the dream. Responses list the IDs in sorted order.

  - `instructions: string or null`

    The guidance given when the dream was created, or `null` if none was given.

  - `model: BetaDreamModelConfig`

    The model that runs a dream, from the request that created it.

    The dream uses this model for all of its work. The response always gives the model as an object, even if the request gave only a model ID.

    - `id: string`

      The ID of the model that runs the dream, as given in the request that created it.

      minLength: 1, maxLength: 256

    - `speed: optional "standard" or "fast"`

      How fast the model generates output for the dream. Always `standard`.

      - `"standard"`

      - `"fast"`

  - `output_behavior: BetaOutputBehavior`

    Where the dream writes its result, as set in the request that created the dream. If that request left out `output_behavior`, the dream used the `create_new` behavior.

    - `BetaOutputBehaviorCreateNew object`

      Write the result to a new memory store that starts as a copy of the input memory store. This is the default.

      The new memory store is in the same workspace as the dream. The dream doesn't change the input memory store.

      - `type: "create_new"`

    - `BetaOutputBehaviorUpdateExisting object`

      Write the result into the input memory store instead of a new memory store.

      The credential must be allowed to write memory stores, or the request returns a 403 error. While another `update_existing` dream on the same memory store hasn't fully stopped, the request returns a 409 error.

      - `type: "update_existing"`

      - `memory_store_id: string`

        The ID of the memory store for the dream to write its result to (`memstore_...`). It must be the memory store in the `memory_store` entry of `inputs`.

        minLength: 1

  - `outputs: array of BetaDreamOutput`

    The memory store that holds the dream's result, as a one-item array, or an empty array until the dream records that memory store.

    The array is empty while the dream is `pending` and for a short time after it starts `running`. It can stay empty if the dream fails or is canceled before then. The memory store holds the complete result only once `status` is `completed`.

    See the [Dreams guide](https://platform.claude.com/docs/en/managed-agents/dreams?sdk=http#use-the-output) for how to review and use the result.

    - `type: "memory_store"`

    - `memory_store_id: string`

      The ID of the memory store that the dream writes its result to (`memstore_...`).

      With `output_behavior` set to `create_new`, this is a new memory store. With `update_existing`, it is the input memory store.

  - `session_id: string or null`

    The ID of the session that runs the dream (`sesn_...`), or `null` if that session hasn't started.

    Stream that session's events to follow what the dream reads and writes.

    See the [Dreams guide](https://platform.claude.com/docs/en/managed-agents/dreams?sdk=http#watch-the-pipeline-run) for how to watch a running dream.

  - `status: BetaDreamStatus`

    Where a dream is in its lifecycle.

    `completed`, `failed`, and `canceled` are final: once a dream has one of these statuses, its status doesn't change again.

    See the [Dreams guide](https://platform.claude.com/docs/en/managed-agents/dreams?sdk=http#lifecycle) for what each status means.

    - `"pending"`

      The dream is waiting to start and hasn't read its inputs yet.

      `outputs` is empty and every `usage` count is zero.

    - `"running"`

      The dream is reading its inputs and writing its result.

      `usage` updates while the dream has this status.

    - `"completed"`

      The dream finished and its output memory store holds the complete result.

    - `"failed"`

      The dream stopped with an error, which `error` describes.

      If `outputs` references a memory store, that memory store keeps what the dream wrote before it stopped.

    - `"canceled"`

      A cancel request stopped the dream before it reached `completed` or `failed`.

      If `outputs` references a memory store, that memory store keeps what the dream wrote. `usage` can keep changing after the cancel.

  - `usage: BetaDreamUsage`

    The dream's token counts, which stop changing once its `status` is `completed` or `failed`. After a cancel, they can keep changing.

    - `cache_creation_input_tokens: number`

      The dream's input tokens that were written to the prompt cache, for both the 5-minute and 1-hour cache durations.

      format: int32

    - `cache_read_input_tokens: number`

      The dream's input tokens that were read from the prompt cache.

      format: int32

    - `input_tokens: number`

      The dream's input tokens that weren't read from or written to the prompt cache.

      format: int32

    - `output_tokens: number`

      The tokens that the model generated for the dream.

      format: int32

## Example

```bash
curl https://api.anthropic.com/v1/dreams/$DREAM_ID \
    -H 'anthropic-version: 2026-10-21' \
    -H 'anthropic-beta: dreaming-2026-04-21' \
    -H "Authorization: Bearer $ANTHROPIC_API_KEY"
```

### Response (200)

```json
{
  "id": "id",
  "archived_at": "2019-12-27T18:11:19.117Z",
  "created_at": "2019-12-27T18:11:19.117Z",
  "ended_at": "2019-12-27T18:11:19.117Z",
  "error": {
    "message": "message",
    "type": "type"
  },
  "inputs": [
    {
      "memory_store_id": "x",
      "type": "memory_store"
    }
  ],
  "instructions": "instructions",
  "model": {
    "id": "x",
    "speed": "standard"
  },
  "output_behavior": {
    "type": "create_new"
  },
  "outputs": [
    {
      "memory_store_id": "memory_store_id",
      "type": "memory_store"
    }
  ],
  "session_id": "session_id",
  "status": "pending",
  "type": "dream",
  "usage": {
    "cache_creation_input_tokens": 0,
    "cache_read_input_tokens": 0,
    "input_tokens": 0,
    "output_tokens": 0
  }
}
```

## Example (Claude Platform on AWS)

```bash
curl https://aws-external-anthropic.$AWS_REGION.api.aws/v1/dreams/$DREAM_ID \
    -H 'anthropic-version: 2026-10-21' \
    -H 'anthropic-beta: dreaming-2026-04-21' \
    --aws-sigv4 "aws:amz:$AWS_REGION:aws-external-anthropic" \
    --user "$AWS_ACCESS_KEY_ID:$AWS_SECRET_ACCESS_KEY" \
    -H "x-amz-security-token: $AWS_SESSION_TOKEN" \
    -H "anthropic-workspace-id: $ANTHROPIC_AWS_WORKSPACE_ID"
```

## Example (Google Cloud, Anthropic managed)

```bash
curl https://claude.googleapis.com/v1/projects/$ANTHROPIC_GOOGLE_CLOUD_PROJECT/locations/global/workspaces/$ANTHROPIC_GOOGLE_CLOUD_WORKSPACE_ID/invoke/v1/dreams/$DREAM_ID \
    -H 'anthropic-version: 2026-10-21' \
    -H 'anthropic-beta: dreaming-2026-04-21' \
    -H "Authorization: Bearer $(gcloud auth application-default print-access-token)"
```