---
title: Get a Model
url: https://platform.claude.com/docs/en/api/beta/models/retrieve
---

# Get a Model

**GET** `/v1/models/{model_id}`

Get a specific model.

The Models API response can be used to determine information about a specific model or resolve a model alias to a model ID.

## Path parameters

- `model_id: string`

  Model identifier or alias.

## Headers

- `"anthropic-version": optional string`

  The version of the Claude API you want to use.

  Read more about versioning and our version history [here](https://platform.claude.com/docs/en/api/versioning?sdk=http).

- `"anthropic-beta": optional array of AnthropicBeta`

  Optional header to specify the beta version(s) you want to use.

  - `string`

  - `"computer-use-2024-10-22"`

  - `"computer-use-2025-01-24"`

  - `"output-128k-2025-02-19"`

  - `"mcp-client-2025-04-04"`

  - `"mcp-client-2025-11-20"`

  - `"dev-full-thinking-2025-05-14"`

  - `"interleaved-thinking-2025-05-14"`

  - `"code-execution-2025-05-22"`

  - `"context-1m-2025-08-07"`

  - `"context-management-2025-06-27"`

  - `"model-context-window-exceeded-2025-08-26"`

  - `"fast-mode-2026-02-01"`

  - `"output-300k-2026-03-24"`

  - `"user-profiles-2026-03-24"`

  - `"user-profiles-2026-08-18"`

  - `"user-profiles-2026-09-04"`

  - `"advisor-tool-2026-03-01"`

  - `"managed-agents-2026-04-01"`

  - `"dreaming-2026-04-21"`

  - `"thinking-token-count-2026-05-13"`

  - `"server-side-fallback-2026-06-01"`

  - `"server-side-fallback-2026-07-01"`

  - `"fallback-credit-2026-06-01"`

  - `"fallback-credit-2026-07-01"`

  - `"agent-memory-2026-07-22"`

  - `"mid-conversation-tool-changes-2026-07-01"`

  - `"compact-2026-01-12"`

  - `"computer-use-2025-11-24"`

  - `"mcp-tunnels-2026-06-22"`

  - `"structured-outputs-2025-11-13"`

  - `"task-budgets-2026-03-13"`

  - `"thinking-display-updates-2026-08-18"`

  - `"mid-conversation-output-config-2026-07-01"`

  - `"thinking-binding-controls-2026-08-01"`

  - `"mid-conversation-system-clear-at-2026-08-21"`

  - `"compact-2026-09-04"`

  - `"inline-tools-2026-09-15"`

  - `"mcp-client-2026-09-15"`

  - `"ce-plugins-2026-09-01"`

  - `"spend-limit-reads-2026-09-26"`

  - `"telemetry-destinations-2026-08-11"`

  - `"webhooks-2026-10-07"`

  - `"admin-user-sign-out-2026-10-08"`

  - `"message-threads-2026-08-12"`

  - `"analytics-usage-cost-2026-08-24"`

  - `"experimental-claude-tag-2026-10-21"`

  - `"admin-ip-allowlist-2026-10-22"`

  - `"ce-claude-code-managed-settings-2026-10-06"`

  - `"ce-connectors-2026-09-16"`

  - `"ce-project-tags-2026-10-09"`

  - `"efs-2026-10-01"`

  - `"google-managed-data-controls-2026-09-01"`

  - `"mcp-client-2026-11-21"`

  - `"platform-efs-attestation-2026-11-05"`

  - `"resumption-2026-10-08"`

  - `"thinking-display-titles-2026-12-01"`

  - `"user-profiles-billing-2026-10-01"`

- `"anthropic-workspace-id": optional string`

  Optional header to select the Workspace for this request. The value is a Workspace ID (for example, `wrkspc_011CZkZaBF1tNoB5wlCeusgy`).

  Only needed for credentials that can act on more than one Workspace. A credential that belongs to a specific Workspace may omit it; if sent, it must match that Workspace.

## Returns

- `BetaModelInfo object`

  - `type: "model"`

    Object type.

    For Models, this is always `"model"`.

    default: model

  - `id: string`

    Unique model identifier.

  - `allowed_fallback_models: array of string or null`

    Model IDs this model accepts as `fallbacks[i].model` on the Messages API. An empty list means the `fallbacks` parameter is not supported for this model as primary.

  - `capabilities: BetaModelCapabilities or null`

    Object mapping capability names to their support details. Keys are always present for all known capabilities.

    - `async_tools: BetaCapabilitySupport`

      Whether the model accepts async tools: the `wait_20261101` tool, a `tool_result` whose `status` is `running`, and later results for the same tool call. When `supported` is false, a request that uses any of them gets a 400 from this model.

      - `supported: boolean`

        Whether this capability is supported by the model.

    - `batch: BetaCapabilitySupport`

      Whether the model supports the Batch API.

    - `citations: BetaCapabilitySupport`

      Whether the model supports citation generation.

    - `code_execution: BetaCapabilitySupport`

      Whether code that the model runs in the code execution tool can call the request's other tools, as in programmatic tool calling and dynamic filtering for web search and web fetch. Support for the code execution tool itself is in `server_tools.code_execution`.

    - `compaction: BetaCompactionCapability or null`

      Server-side compaction support (the top-level `compaction` parameter) and the accepted `compaction.type` values.

      - `summarize: BetaCapabilitySupport`

        Whether the summarize compaction type is supported.

      - `supported: boolean`

        Whether this capability is supported by the model.

    - `context_management: BetaContextManagementCapability`

      Context management support and available strategies.

      - `clear_thinking_20251015: BetaCapabilitySupport or null`

        Whether the clear_thinking_20251015 strategy is supported.

      - `clear_tool_uses_20250919: BetaCapabilitySupport or null`

        Whether the clear_tool_uses_20250919 strategy is supported.

      - `compact_20260112: BetaCapabilitySupport or null`

        Whether the compact_20260112 strategy is supported.

      - `supported: boolean`

        Whether this capability is supported by the model.

    - `effort: BetaEffortCapability`

      Effort (reasoning_effort) support and available levels.

      - `high: BetaCapabilitySupport`

        Whether the model supports high effort level.

      - `low: BetaCapabilitySupport`

        Whether the model supports low effort level.

      - `max: BetaCapabilitySupport`

        Whether the model supports max effort level.

      - `medium: BetaCapabilitySupport`

        Whether the model supports medium effort level.

      - `supported: boolean`

        Whether this capability is supported by the model.

      - `xhigh: BetaCapabilitySupport or null`

        Whether the model supports xhigh effort level.

    - `image_input: BetaCapabilitySupport`

      Whether the model accepts image content blocks.

    - `pdf_input: BetaCapabilitySupport`

      Whether the model accepts PDF content blocks.

    - `server_tools: BetaServerToolsCapability`

      Whether this model supports the web search and code execution server tools. `supported` is true when the model supports at least one of the tools. A supported tool can still be rejected for your organization, for example when an admin has turned web search off.

      - `code_execution: BetaCapabilitySupport`

        Whether the model supports the code execution tool: true when the model supports at least one version of the tool, not necessarily every version.

      - `supported: boolean`

        Whether this capability is supported by the model.

      - `web_search: BetaCapabilitySupport`

        Whether the model supports the web search tool: true when the model supports at least one version of the tool, not necessarily every version.

    - `structured_outputs: BetaCapabilitySupport`

      Whether the model supports structured output / JSON mode / strict tool schemas.

    - `thinking: BetaThinkingCapability`

      Thinking capability and supported type configurations.

      - `supported: boolean`

        Whether this capability is supported by the model.

      - `types: BetaThinkingTypes`

        Supported thinking type configurations.

        - `adaptive: BetaCapabilitySupport`

          Whether the model accepts thinking with type 'adaptive' (the model decides whether and how much to think).

        - `between_tools: BetaCapabilitySupport`

          Whether the model accepts thinking with type 'between_tools' (thinking turned off, and any short progress updates the model writes between tool calls come back as thinking blocks). False exactly when a request that sends it gets a 400 from this model. A request that sends 'between_tools' can still be rejected for another reason, such as an effort level the model does not allow with thinking off.

        - `disabled: BetaCapabilitySupport`

          Whether the model accepts thinking with type 'disabled' (thinking turned off). False exactly when a request that sends it gets a 400 from this model. True on a model that does not support thinking. A request that sends 'disabled' can still be rejected for another reason, such as an effort level the model does not allow with thinking off.

        - `enabled: BetaCapabilitySupport`

          Whether the model accepts thinking with type 'enabled' (extended thinking with a caller-set `budget_tokens`).

  - `created_at: string`

    RFC 3339 datetime string representing the time at which the model was released. May be set to an epoch value if the release date is unknown.

    format: date-time

  - `deprecated_at: string or null`

    RFC 3339 datetime string representing the time of the model's most recent deprecation. Populated for `deprecated` and `retired` models; `null` while the model is `active`.

    format: date-time

  - `display_name: string`

    A human-readable name for the model.

  - `lifecycle: "active" or "deprecated" or "retired"`

    The model's current lifecycle stage.

    - `active`: The model is available for use, open to new adopters, and not scheduled for retirement.
    - `deprecated`: The model remains callable for organizations with existing access, but is headed for retirement and closed to new adopters.
    - `retired`: The model is no longer available for use; inference requests naming it fail. It remains in the catalogue as the historical record of its retirement.

    default: active

    - `"active"`

    - `"deprecated"`

    - `"retired"`

  - `line: BetaModelLine or null`

    The model line this model belongs to, such as `opus` for both Claude Opus 4.5 and Claude Opus 4.6. More lines may be added. `null` when the model belongs to no line; do not infer a line from the `id`.

    - `"haiku"`

    - `"sonnet"`

    - `"opus"`

    - `"fable"`

    - `"mythos"`

  - `max_input_tokens: number or null`

    Maximum input context window size in tokens for this model.

  - `max_tokens: number or null`

    Maximum value for the `max_tokens` parameter when using this model.

  - `retires_at: string or null`

    RFC 3339 datetime string representing the model's currently scheduled retirement date. The schedule can be revised until retirement occurs; `null` while the model is `active` or while no retirement is scheduled. A past date on a `deprecated` model means retirement is overdue, not that it has occurred: `lifecycle` is the retirement signal.

    format: date-time

## Errors

Any method can also return the general [HTTP errors](https://platform.claude.com/docs/en/api/errors?sdk=http).

Each code below is the value of `error.details.error_code` in the response body.

- `claude_code_key_creator_not_member` (HTTP status 400)

  The API key belongs to the Claude Code workspace, and the user who created it is no longer a member of the organization or of that workspace.

- `organization_on_hold` (HTTP status 400)

  Anthropic has disabled the organization for trust and safety reasons. An organization disabled for any other reason, such as billing, does not get this code. `appeal_url`, when present, is where the organization can appeal.

## Example

```bash
curl https://api.anthropic.com/v1/models/$MODEL_ID \
    -H 'anthropic-version: 2026-10-21' \
    -H "Authorization: Bearer $ANTHROPIC_API_KEY"
```

### Response (200)

```json
{
  "id": "claude-opus-5-5",
  "allowed_fallback_models": [
    "string"
  ],
  "capabilities": {
    "async_tools": {
      "supported": true
    },
    "batch": {
      "supported": true
    },
    "citations": {
      "supported": true
    },
    "code_execution": {
      "supported": true
    },
    "compaction": {
      "summarize": {
        "supported": true
      },
      "supported": true
    },
    "context_management": {
      "clear_thinking_20251015": {
        "supported": true
      },
      "clear_tool_uses_20250919": {
        "supported": true
      },
      "compact_20260112": {
        "supported": true
      },
      "supported": true
    },
    "effort": {
      "high": {
        "supported": true
      },
      "low": {
        "supported": true
      },
      "max": {
        "supported": true
      },
      "medium": {
        "supported": true
      },
      "supported": true,
      "xhigh": {
        "supported": true
      }
    },
    "image_input": {
      "supported": true
    },
    "pdf_input": {
      "supported": true
    },
    "server_tools": {
      "code_execution": {
        "supported": true
      },
      "supported": true,
      "web_search": {
        "supported": true
      }
    },
    "structured_outputs": {
      "supported": true
    },
    "thinking": {
      "supported": true,
      "types": {
        "adaptive": {
          "supported": true
        },
        "between_tools": {
          "supported": true
        },
        "disabled": {
          "supported": true
        },
        "enabled": {
          "supported": true
        }
      }
    }
  },
  "created_at": "2026-09-21T00:00:00Z",
  "deprecated_at": "2019-12-27T18:11:19.117Z",
  "display_name": "Claude Opus 5.5",
  "lifecycle": "active",
  "line": "opus",
  "max_input_tokens": 0,
  "max_tokens": 0,
  "retires_at": "2019-12-27T18:11:19.117Z",
  "type": "model"
}
```

## Example (Claude Platform on AWS)

```bash
curl https://aws-external-anthropic.$AWS_REGION.api.aws/v1/models/$MODEL_ID \
    -H 'anthropic-version: 2026-10-21' \
    --aws-sigv4 "aws:amz:$AWS_REGION:aws-external-anthropic" \
    --user "$AWS_ACCESS_KEY_ID:$AWS_SECRET_ACCESS_KEY" \
    -H "x-amz-security-token: $AWS_SESSION_TOKEN" \
    -H "anthropic-workspace-id: $ANTHROPIC_AWS_WORKSPACE_ID"
```

## Example (Google Cloud, Anthropic managed)

```bash
curl https://claude.googleapis.com/v1/projects/$ANTHROPIC_GOOGLE_CLOUD_PROJECT/locations/global/workspaces/$ANTHROPIC_GOOGLE_CLOUD_WORKSPACE_ID/invoke/v1/models/$MODEL_ID \
    -H 'anthropic-version: 2026-10-21' \
    -H "Authorization: Bearer $(gcloud auth application-default print-access-token)"
```