---
title: Get Activity Summaries
url: https://platform.claude.com/docs/en/api/beta/organization/analytics/summaries/list
---

# Get Activity Summaries

**GET** `/v1/organizations/analytics/summaries`

Get organization-wide activity summaries for a date range.

Returns one entry per day from `starting_date` (inclusive) to `ending_date`
(exclusive) in `data`, the same `data` / `next_page` envelope as the other
analytics list endpoints; the series is currently returned in full, so
`next_page` is always null.
Data is typically available with a 1-day lag and may be revised by a few
percent over the following days: when `ending_date` is omitted it
defaults to the most recent available day + 1, so the last entry covers
the most recent available day. The series can be scoped to an RBAC group
via `filter[]=rbac_group_id:{id}`. Available to organizations on a Claude
Enterprise plan. Requires an API key with the `read:analytics` scope.

## Query parameters

- `starting_date: string`

  UTC date in YYYY-MM-DD format. Start of the date range (inclusive). Data is typically available with a 1-day lag (varies by query; the error for a too-recent date names the latest available day) and may be revised by a few percent over the following days. No earlier than 2026-01-01.

  format: date

- `ending_date: optional string`

  UTC date in YYYY-MM-DD format. End of the date range (exclusive). Data is typically available with a 1-day lag, so this can be at most today — which is also the default when omitted, making the last entry cover the most recent available day. Data may be revised by a few percent over the following days. The range may span at most 366 days.

  format: date

- `"filter[]": optional array of string`

  Filters as `dimension:value`. Only `rbac_group_id` is supported (e.g. `filter[]=rbac_group_id:{id}`); repeat the param to OR across groups. Scopes the whole day series to members of the matching group(s), re-aggregated from member-level activity — org-wide seat/invite fields and the adoption rates derived from them are null on scoped rows. `rbac_group_id` accepts the tagged id (`rbac_group_...`, as emitted in responses and by the spend-limits API) or a bare group UUID, and matches users who held the group at any point during each UTC day (time-of-usage attribution). At most 100 entries.

  maxItems: 100

- `limit: optional number`

  Number of results per page (1-1000, default 100). The day series (at most 366 entries) is currently returned in full in a single page, so `limit` does not yet shorten it.

  minimum: 1, maximum: 1000

- `page: optional string`

  Opaque cursor from a previous response's `next_page` field. `next_page` is currently always null, so there is never a cursor to send.

## Headers

- `"anthropic-version": optional string`

  The version of the Claude API you want to use.

  Read more about versioning and our version history [here](https://platform.claude.com/docs/en/api/versioning?sdk=http).

## Returns

- `data: array of BetaAnalyticsSingleDayActivitySummary`

  One entry per day in the requested range, ascending by date.

  - `assigned_seat_count: number or null`

    Number of seats currently assigned to members. Null when the response is scoped to an RBAC group — seat assignment is org-wide and has no per-group analogue.

  - `cowork_daily_active_user_count: number`

    Number of users with Cowork activity on the requested day

  - `cowork_monthly_active_user_count: number`

    Number of users with Cowork activity in the 30-day rolling window

  - `cowork_weekly_active_user_count: number`

    Number of users with Cowork activity in the 7-day rolling window

  - `daily_active_user_count: number`

    Number of users with token consumption on the requested day

  - `daily_adoption_rate: number or null`

    Percentage of assigned seats with activity on the requested day (`DAU / assigned_seat_count * 100`). Null when the response is scoped to an RBAC group.

  - `ending_at: string`

    End of the aggregation period (exclusive), UTC midnight in RFC 3339 format (e.g. `2026-01-16T00:00:00Z`).

    format: date-time

  - `monthly_active_user_count: number`

    Number of users with token consumption in the 30-day rolling window

  - `monthly_adoption_rate: number or null`

    Percentage of assigned seats with activity in the 30-day rolling window (`MAU / assigned_seat_count * 100`). Null when the response is scoped to an RBAC group.

  - `pending_invite_count: number or null`

    Number of pending invitations to join the organization. Null when the response is scoped to an RBAC group.

  - `starting_at: string`

    Start of the aggregation period (inclusive), UTC midnight in RFC 3339 format (e.g. `2026-01-15T00:00:00Z`).

    format: date-time

  - `weekly_active_user_count: number`

    Number of users with token consumption in the 7-day rolling window

  - `weekly_adoption_rate: number or null`

    Percentage of assigned seats with activity in the 7-day rolling window (`WAU / assigned_seat_count * 100`). Null when the response is scoped to an RBAC group.

  - `chat_cowork_unified_daily_active_user_count: optional number or null`

    Number of users with activity in Chat and Cowork unified on the requested day. Omitted from the response where Chat and Cowork unified is not available.

  - `chat_cowork_unified_monthly_active_user_count: optional number or null`

    Number of users with activity in Chat and Cowork unified in the 28-day rolling window (30 days when the request filters by `rbac_group_id`). Omitted from the response where Chat and Cowork unified is not available.

  - `chat_cowork_unified_weekly_active_user_count: optional number or null`

    Number of users with activity in Chat and Cowork unified in the 7-day rolling window. Omitted from the response where Chat and Cowork unified is not available.

  - `chat_daily_active_user_count: optional number or null`

    Number of users with claude.ai (chat) activity on the requested day. Omitted from the response while the per-product breakdown is not enabled for this organization.

  - `chat_monthly_active_user_count: optional number or null`

    Number of users with claude.ai (chat) activity in the 30-day rolling window. Omitted from the response while the per-product breakdown is not enabled for this organization.

  - `chat_weekly_active_user_count: optional number or null`

    Number of users with claude.ai (chat) activity in the 7-day rolling window. Omitted from the response while the per-product breakdown is not enabled for this organization.

  - `claude_code_daily_active_user_count: optional number or null`

    Number of users with Claude Code activity on the requested day. Omitted from the response while the per-product breakdown is not enabled for this organization.

  - `claude_code_monthly_active_user_count: optional number or null`

    Number of users with Claude Code activity in the 30-day rolling window. Omitted from the response while the per-product breakdown is not enabled for this organization.

  - `claude_code_weekly_active_user_count: optional number or null`

    Number of users with Claude Code activity in the 7-day rolling window. Omitted from the response while the per-product breakdown is not enabled for this organization.

  - `claude_design_daily_active_user_count: optional number or null`

    Number of users with Claude Design activity on the requested day. Omitted from the response while the per-product breakdown is not enabled for this organization.

  - `claude_design_monthly_active_user_count: optional number or null`

    Number of users with Claude Design activity in the 30-day rolling window. Omitted from the response while the per-product breakdown is not enabled for this organization.

  - `claude_design_weekly_active_user_count: optional number or null`

    Number of users with Claude Design activity in the 7-day rolling window. Omitted from the response while the per-product breakdown is not enabled for this organization.

  - `claude_tag_daily_active_user_count: optional number or null`

    Number of Slack users active in Claude Tag on the requested day. Counts distinct Slack users, including users who have not linked a Claude account, so it can exceed `daily_active_user_count` and `assigned_seat_count`. Null on a day with no measured value, when Claude Tag data cannot be read for the request, and when the response is scoped to an RBAC group, because an unlinked user belongs to no group. Omitted from the response on deployments that do not offer Claude Tag reporting.

  - `claude_tag_monthly_active_user_count: optional number or null`

    Number of Slack users active in Claude Tag in the 28-day rolling window. Counts distinct Slack users, including users who have not linked a Claude account, so it can exceed `daily_active_user_count` and `assigned_seat_count`. Null on a day with no measured value, when Claude Tag data cannot be read for the request, and when the response is scoped to an RBAC group, because an unlinked user belongs to no group. Omitted from the response on deployments that do not offer Claude Tag reporting.

  - `claude_tag_weekly_active_user_count: optional number or null`

    Number of Slack users active in Claude Tag in the 7-day rolling window. Counts distinct Slack users, including users who have not linked a Claude account, so it can exceed `daily_active_user_count` and `assigned_seat_count`. Null on a day with no measured value, when Claude Tag data cannot be read for the request, and when the response is scoped to an RBAC group, because an unlinked user belongs to no group. Omitted from the response on deployments that do not offer Claude Tag reporting.

  - `office_agent_daily_active_user_count: optional number or null`

    Number of users with Claude in Office activity on the requested day. Omitted from the response while the per-product breakdown is not enabled for this organization.

  - `office_agent_monthly_active_user_count: optional number or null`

    Number of users with Claude in Office activity in the 30-day rolling window. Omitted from the response while the per-product breakdown is not enabled for this organization.

  - `office_agent_weekly_active_user_count: optional number or null`

    Number of users with Claude in Office activity in the 7-day rolling window. Omitted from the response while the per-product breakdown is not enabled for this organization.

  - `science_daily_active_user_count: optional number or null`

    Number of users with Claude Science activity on the requested day. Omitted from the response while the per-product breakdown is not enabled for this organization.

  - `science_entitled_user_count: optional number or null`

    Number of users with a Claude Science seat entitlement (per-seat RBAC) at the time of the daily snapshot. The funnel top; independent of the org-level Claude Science toggle. Null when the response is scoped to an RBAC group — entitlement is org-wide and has no per-group analogue. Omitted from the response while the per-product breakdown is not enabled for this organization.

  - `science_monthly_active_user_count: optional number or null`

    Number of users with Claude Science activity in the 30-day rolling window. Omitted from the response while the per-product breakdown is not enabled for this organization.

  - `science_weekly_active_user_count: optional number or null`

    Number of users with Claude Science activity in the 7-day rolling window. Omitted from the response while the per-product breakdown is not enabled for this organization.

- `next_page: string or null`

  Opaque cursor for the next page, or null if no more results. Currently always null: the day series is returned in full.

## Example

```bash
curl -G https://api.anthropic.com/v1/organizations/analytics/summaries \
    -H 'anthropic-version: 2026-10-21' \
    -H "Authorization: Bearer $ANTHROPIC_API_KEY" \
    -d 'starting_date=2026-09-01'
```

### Response (200)

```json
{
  "data": [
    {
      "assigned_seat_count": 0,
      "cowork_daily_active_user_count": 0,
      "cowork_monthly_active_user_count": 0,
      "cowork_weekly_active_user_count": 0,
      "daily_active_user_count": 0,
      "daily_adoption_rate": 0,
      "ending_at": "2019-12-27T18:11:19.117Z",
      "monthly_active_user_count": 0,
      "monthly_adoption_rate": 0,
      "pending_invite_count": 0,
      "starting_at": "2019-12-27T18:11:19.117Z",
      "weekly_active_user_count": 0,
      "weekly_adoption_rate": 0,
      "chat_cowork_unified_daily_active_user_count": 0,
      "chat_cowork_unified_monthly_active_user_count": 0,
      "chat_cowork_unified_weekly_active_user_count": 0,
      "chat_daily_active_user_count": 0,
      "chat_monthly_active_user_count": 0,
      "chat_weekly_active_user_count": 0,
      "claude_code_daily_active_user_count": 0,
      "claude_code_monthly_active_user_count": 0,
      "claude_code_weekly_active_user_count": 0,
      "claude_design_daily_active_user_count": 0,
      "claude_design_monthly_active_user_count": 0,
      "claude_design_weekly_active_user_count": 0,
      "claude_tag_daily_active_user_count": 0,
      "claude_tag_monthly_active_user_count": 0,
      "claude_tag_weekly_active_user_count": 0,
      "office_agent_daily_active_user_count": 0,
      "office_agent_monthly_active_user_count": 0,
      "office_agent_weekly_active_user_count": 0,
      "science_daily_active_user_count": 0,
      "science_entitled_user_count": 0,
      "science_monthly_active_user_count": 0,
      "science_weekly_active_user_count": 0
    }
  ],
  "next_page": "next_page"
}
```