---
title: Get Agent (Amazon Bedrock)
url: https://platform.claude.com/docs/en/api/beta/bedrock/agents/retrieve
---

# Get Agent (Amazon Bedrock)

**GET** `/anthropic/v1/agents/{agent_id}`

Get Agent

## Path parameters

- `agent_id: string`

  Unique identifier of the agent to retrieve.

## Query parameters

- `version: optional number`

  Agent version. Omit for the most recent version. Must be at least 1 if specified.

  format: int32

## Headers

- `"anthropic-version": optional string`

  The version of the Claude API you want to use.

  Read more about versioning and our version history [here](https://platform.claude.com/docs/en/api/versioning?sdk=http).

- `"anthropic-beta": optional array of AnthropicBeta`

  This endpoint is in beta: requests must send `managed-agents-2026-04-01` in this header.

  - `string`

  - `"computer-use-2024-10-22"`

  - `"computer-use-2025-01-24"`

  - `"output-128k-2025-02-19"`

  - `"mcp-client-2025-04-04"`

  - `"mcp-client-2025-11-20"`

  - `"dev-full-thinking-2025-05-14"`

  - `"interleaved-thinking-2025-05-14"`

  - `"code-execution-2025-05-22"`

  - `"context-1m-2025-08-07"`

  - `"context-management-2025-06-27"`

  - `"model-context-window-exceeded-2025-08-26"`

  - `"fast-mode-2026-02-01"`

  - `"output-300k-2026-03-24"`

  - `"user-profiles-2026-03-24"`

  - `"user-profiles-2026-08-18"`

  - `"user-profiles-2026-09-04"`

  - `"advisor-tool-2026-03-01"`

  - `"managed-agents-2026-04-01"`

  - `"dreaming-2026-04-21"`

  - `"thinking-token-count-2026-05-13"`

  - `"server-side-fallback-2026-06-01"`

  - `"server-side-fallback-2026-07-01"`

  - `"fallback-credit-2026-06-01"`

  - `"fallback-credit-2026-07-01"`

  - `"agent-memory-2026-07-22"`

  - `"mid-conversation-tool-changes-2026-07-01"`

  - `"compact-2026-01-12"`

  - `"computer-use-2025-11-24"`

  - `"mcp-tunnels-2026-06-22"`

  - `"structured-outputs-2025-11-13"`

  - `"task-budgets-2026-03-13"`

  - `"thinking-display-updates-2026-08-18"`

  - `"mid-conversation-output-config-2026-07-01"`

  - `"thinking-binding-controls-2026-08-01"`

  - `"mid-conversation-system-clear-at-2026-08-21"`

  - `"compact-2026-09-04"`

  - `"inline-tools-2026-09-15"`

  - `"mcp-client-2026-09-15"`

  - `"ce-plugins-2026-09-01"`

  - `"spend-limit-reads-2026-09-26"`

  - `"telemetry-destinations-2026-08-11"`

  - `"webhooks-2026-10-07"`

  - `"admin-user-sign-out-2026-10-08"`

  - `"message-threads-2026-08-12"`

  - `"analytics-usage-cost-2026-08-24"`

  - `"experimental-claude-tag-2026-10-21"`

  - `"admin-ip-allowlist-2026-10-22"`

  - `"ce-claude-code-managed-settings-2026-10-06"`

  - `"ce-connectors-2026-09-16"`

  - `"ce-project-tags-2026-10-09"`

  - `"efs-2026-10-01"`

  - `"google-managed-data-controls-2026-09-01"`

  - `"mcp-client-2026-11-21"`

  - `"platform-efs-attestation-2026-11-05"`

  - `"resumption-2026-10-08"`

  - `"thinking-display-titles-2026-12-01"`

  - `"user-profiles-billing-2026-10-01"`

## Returns

- `BetaManagedAgentsBedrockAgent object`

  A Managed Agents `agent` on Amazon Bedrock.

  - `type: "agent"`

  - `id: string`

    Unique identifier of the agent.

    pattern: ^agent_(local_)?01[1-9A-HJ-NP-Za-km-z]{22}$

  - `archived_at: string or null`

    When the agent was archived. Null if not archived.

    format: date-time

  - `created_at: string`

    When version 1 was created. The same on every version.

    format: date-time

  - `created_by: BetaManagedAgentsCallerIdentity or null`

    The caller that created the agent. The same on every version. Null when no creator was recorded.

    - `BetaManagedAgentsPersonActor object`

      A person who signed in through an identity provider.

      - `type: "person_actor"`

      - `issuer: string`

        The person's identity provider.

        maxLength: 512

      - `subject: string`

        The person's subject at that identity provider.

        maxLength: 1024

    - `BetaManagedAgentsRoleActor object`

      An IAM role.

      - `type: "role_actor"`

      - `arn: string`

        The IAM role's ARN.

        maxLength: 768

      - `role_id: string`

        The IAM role's unique ID.

        maxLength: 128

    - `BetaManagedAgentsIAMUserActor object`

      An IAM user.

      - `type: "iam_user_actor"`

      - `arn: string`

        The IAM user's ARN at the time of the request. Renaming the user changes its ARN and not its ID.

        maxLength: 768

      - `iam_user_id: string`

        The IAM user's unique ID.

        maxLength: 128

    - `BetaManagedAgentsRootUserActor object`

      The root user of an AWS account.

      - `type: "root_user_actor"`

      - `arn: string`

        The root user's ARN.

        maxLength: 768

  - `description: string or null`

    Description of what the agent does. Null until set.

  - `mcp_servers: array of BetaManagedAgentsGatewayMCPServer`

    MCP servers the agent connects to.

    - `BetaManagedAgentsAWSAgentCoreGatewayMCPServer object`

      MCP server connection through an Amazon Bedrock AgentCore gateway as returned in API responses.

      - `type: "aws_agentcore_gateway"`

      - `gateway_arn: string`

        ARN of the gateway.

      - `name: string`

        Unique name of this server, referenced by mcp_toolset configurations.

  - `metadata: map[string]`

    Arbitrary key-value metadata.

  - `model: BetaManagedAgentsModelConfig`

    Model the agent uses.

    - `id: BetaManagedAgentsModel`

      The model that will power your agent.

      See [models](https://docs.anthropic.com/en/docs/models-overview) for additional details and options.

      - `"claude-opus-5-6"`

        Powerful intelligence for coding, knowledge work, and long-running agents

      - `"claude-sonnet-5-6"`

        Efficient model for coding and agents

      - `"claude-fable-5-2"`

        Built for the most ambitious work in coding, enterprise workflows, and the sciences

      - `"claude-haiku-5-5"`

        Fastest model for high-volume, real-time tasks

      - `"claude-sonnet-5-5"`

        Efficient model for coding and agents

      - `"claude-opus-5-5"`

        Powerful intelligence for coding, knowledge work, and long-running agents

      - `"claude-fable-5-1"`

        Frontier intelligence for ambitious tasks across coding, scientific discovery, and enterprise workflows

      - `"claude-sonnet-5"`

        Efficient model for coding and agents

      - `"claude-fable-5"`

        Next generation of intelligence for the hardest knowledge work and coding problems

      - `"claude-opus-5"`

        Powerful intelligence for long-running agents and coding

      - `"claude-opus-4-8"`

        Powerful intelligence for long-running agents and coding

      - `"claude-opus-4-7"`

        Powerful intelligence for long-running agents and coding

      - `"claude-opus-4-6"`

        Powerful intelligence for long-running agents and coding

      - `"claude-sonnet-4-6"`

        Best combination of speed and intelligence

      - `"claude-haiku-4-5"`

      - `"claude-haiku-4-5-20251001"`

      - `"claude-opus-4-5"`

        **Deprecated**: Will reach end-of-life on January 22, 2027. Please migrate to claude-opus-5-5. Visit https://docs.anthropic.com/en/docs/resources/model-deprecations for more information.

        Powerful intelligence for long-running agents and coding

      - `"claude-opus-4-5-20251101"`

        **Deprecated**: Will reach end-of-life on January 22, 2027. Please migrate to claude-opus-5-5. Visit https://docs.anthropic.com/en/docs/resources/model-deprecations for more information.

        Powerful intelligence for long-running agents and coding

      - `string`

    - `effort: optional BetaManagedAgentsEffortLow or BetaManagedAgentsEffortMedium or BetaManagedAgentsEffortHigh or 2 more`

      How hard Claude works on each inference call. One of `low`, `medium`, `high`, `xhigh`, `max`. Always present; resolved to the per-model default at save time when not supplied.

      - `BetaManagedAgentsEffortLow object`

        Low effort. Favors latency over reasoning depth.

        - `type: "low"`

      - `BetaManagedAgentsEffortMedium object`

        Medium effort. Balances latency and reasoning depth.

        - `type: "medium"`

      - `BetaManagedAgentsEffortHigh object`

        High effort. Favors reasoning depth.

        - `type: "high"`

      - `BetaManagedAgentsEffortXHigh object`

        Extra-high effort. Not all models accept this level.

        - `type: "xhigh"`

      - `BetaManagedAgentsEffortMax object`

        Maximum effort. Favors reasoning depth over latency.

        - `type: "max"`

    - `inference_geo: optional string`

      Geographic region for model inference. When unset, requests fall through to the workspace's default_inference_geo.

    - `speed: optional "standard" or "fast"`

      Inference speed mode. `fast` provides significantly faster output token generation at premium pricing. Defaults to `standard`. Not all models support `fast`; invalid combinations are rejected at create time.

      - `"standard"`

      - `"fast"`

  - `multiagent: BetaManagedAgentsBedrockMultiagent or null`

    Multiagent orchestration configuration. Null when the agent is single-threaded.

    - `BetaManagedAgentsBedrockMultiagentCoordinator object`

      Resolved coordinator topology with a concrete agent roster.

      - `type: "coordinator"`

      - `agents: array of BetaManagedAgentsBedrockMultiagentRosterEntry`

        Agents the coordinator may spawn as session threads, each resolved to a specific version.

        - `BetaManagedAgentsAgentReference object`

          A resolved agent reference with a concrete version.

          - `type: "agent"`

          - `id: string`

          - `version: number`

            format: int32

  - `name: string`

    Human-readable name of the agent.

  - `resource_arn: string or null`

    ARN of the agent itself, not of an IAM role. It never changes. Null for an agent that was created without one.

    maxLength: 512

  - `skills: array of BetaManagedAgentsSandboxSkill`

    Folders of skills available to the agent.

    - `BetaManagedAgentsSandboxPathSkill object`

      A folder in the session's sandbox that contains skills, as returned in API responses.

      - `type: "sandbox_path"`

      - `path: string`

        Absolute path of the folder.

    - `BetaManagedAgentsS3MountSkill object`

      An S3 folder that contains skills, as returned in API responses.

      - `type: "s3_mount"`

      - `mount_path: string`

        Where the folder is mounted in the sandbox.

      - `region: string`

        AWS Region of the bucket.

      - `s3_uri: string`

        The S3 folder, with exactly one trailing `/`. `{session_id}` is returned as written.

  - `system: string or null`

    System prompt. Null until set.

  - `tools: array of BetaManagedAgentsBedrockAgentTool`

    Tool configurations available to the agent, with every default filled in.

    - `BetaManagedAgentsAgentToolset20260401 object`

      - `type: "agent_toolset_20260401"`

      - `configs: array of BetaManagedAgentsAgentToolConfig`

        - `BetaManagedAgentsBashToolConfig object`

          Configuration for the bash tool.

          - `type: "bash"`

          - `enabled: boolean`

          - `name: "bash"`

          - `permission_policy: BetaManagedAgentsAlwaysAllowPolicy or BetaManagedAgentsAlwaysAskPolicy or BetaManagedAgentsAutoPolicy`

            Permission policy for tool execution.

            - `BetaManagedAgentsAlwaysAllowPolicy object`

              Tool calls are automatically approved without user confirmation.

              - `type: "always_allow"`

            - `BetaManagedAgentsAlwaysAskPolicy object`

              Tool calls require user confirmation before execution.

              - `type: "always_ask"`

            - `BetaManagedAgentsAutoPolicy object`

              The server decides each tool call individually: it judges, from the tool, its input, and the session content so far, whether the call is safe to execute or high-risk, and evaluates it to allow when judged safe and to deny when judged high-risk. A call the server cannot reach a judgement on evaluates to ask, or for some causes to deny, for example when the organization is out of credits or has reached a spend limit.

              - `type: "auto"`

        - `BetaManagedAgentsEditToolConfig object`

          Configuration for the edit tool.

          - `type: "edit"`

          - `enabled: boolean`

          - `name: "edit"`

          - `permission_policy: BetaManagedAgentsAlwaysAllowPolicy or BetaManagedAgentsAlwaysAskPolicy or BetaManagedAgentsAutoPolicy`

            Permission policy for tool execution.

            - `BetaManagedAgentsAlwaysAllowPolicy object`

              Tool calls are automatically approved without user confirmation.

            - `BetaManagedAgentsAlwaysAskPolicy object`

              Tool calls require user confirmation before execution.

            - `BetaManagedAgentsAutoPolicy object`

              The server decides each tool call individually: it judges, from the tool, its input, and the session content so far, whether the call is safe to execute or high-risk, and evaluates it to allow when judged safe and to deny when judged high-risk. A call the server cannot reach a judgement on evaluates to ask, or for some causes to deny, for example when the organization is out of credits or has reached a spend limit.

        - `BetaManagedAgentsReadToolConfig object`

          Configuration for the read tool.

          - `type: "read"`

          - `enabled: boolean`

          - `name: "read"`

          - `permission_policy: BetaManagedAgentsAlwaysAllowPolicy or BetaManagedAgentsAlwaysAskPolicy or BetaManagedAgentsAutoPolicy`

            Permission policy for tool execution.

            - `BetaManagedAgentsAlwaysAllowPolicy object`

              Tool calls are automatically approved without user confirmation.

            - `BetaManagedAgentsAlwaysAskPolicy object`

              Tool calls require user confirmation before execution.

            - `BetaManagedAgentsAutoPolicy object`

              The server decides each tool call individually: it judges, from the tool, its input, and the session content so far, whether the call is safe to execute or high-risk, and evaluates it to allow when judged safe and to deny when judged high-risk. A call the server cannot reach a judgement on evaluates to ask, or for some causes to deny, for example when the organization is out of credits or has reached a spend limit.

        - `BetaManagedAgentsWriteToolConfig object`

          Configuration for the write tool.

          - `type: "write"`

          - `enabled: boolean`

          - `name: "write"`

          - `permission_policy: BetaManagedAgentsAlwaysAllowPolicy or BetaManagedAgentsAlwaysAskPolicy or BetaManagedAgentsAutoPolicy`

            Permission policy for tool execution.

            - `BetaManagedAgentsAlwaysAllowPolicy object`

              Tool calls are automatically approved without user confirmation.

            - `BetaManagedAgentsAlwaysAskPolicy object`

              Tool calls require user confirmation before execution.

            - `BetaManagedAgentsAutoPolicy object`

              The server decides each tool call individually: it judges, from the tool, its input, and the session content so far, whether the call is safe to execute or high-risk, and evaluates it to allow when judged safe and to deny when judged high-risk. A call the server cannot reach a judgement on evaluates to ask, or for some causes to deny, for example when the organization is out of credits or has reached a spend limit.

        - `BetaManagedAgentsGlobToolConfig object`

          Configuration for the glob tool.

          - `type: "glob"`

          - `enabled: boolean`

          - `name: "glob"`

          - `permission_policy: BetaManagedAgentsAlwaysAllowPolicy or BetaManagedAgentsAlwaysAskPolicy or BetaManagedAgentsAutoPolicy`

            Permission policy for tool execution.

            - `BetaManagedAgentsAlwaysAllowPolicy object`

              Tool calls are automatically approved without user confirmation.

            - `BetaManagedAgentsAlwaysAskPolicy object`

              Tool calls require user confirmation before execution.

            - `BetaManagedAgentsAutoPolicy object`

              The server decides each tool call individually: it judges, from the tool, its input, and the session content so far, whether the call is safe to execute or high-risk, and evaluates it to allow when judged safe and to deny when judged high-risk. A call the server cannot reach a judgement on evaluates to ask, or for some causes to deny, for example when the organization is out of credits or has reached a spend limit.

        - `BetaManagedAgentsGrepToolConfig object`

          Configuration for the grep tool.

          - `type: "grep"`

          - `enabled: boolean`

          - `name: "grep"`

          - `permission_policy: BetaManagedAgentsAlwaysAllowPolicy or BetaManagedAgentsAlwaysAskPolicy or BetaManagedAgentsAutoPolicy`

            Permission policy for tool execution.

            - `BetaManagedAgentsAlwaysAllowPolicy object`

              Tool calls are automatically approved without user confirmation.

            - `BetaManagedAgentsAlwaysAskPolicy object`

              Tool calls require user confirmation before execution.

            - `BetaManagedAgentsAutoPolicy object`

              The server decides each tool call individually: it judges, from the tool, its input, and the session content so far, whether the call is safe to execute or high-risk, and evaluates it to allow when judged safe and to deny when judged high-risk. A call the server cannot reach a judgement on evaluates to ask, or for some causes to deny, for example when the organization is out of credits or has reached a spend limit.

        - `BetaManagedAgentsWebFetchToolConfig object`

          Configuration for the web_fetch tool.

          - `type: "web_fetch"`

          - `enabled: boolean`

          - `name: "web_fetch"`

          - `permission_policy: BetaManagedAgentsAlwaysAllowPolicy or BetaManagedAgentsAlwaysAskPolicy or BetaManagedAgentsAutoPolicy`

            Permission policy for tool execution.

            - `BetaManagedAgentsAlwaysAllowPolicy object`

              Tool calls are automatically approved without user confirmation.

            - `BetaManagedAgentsAlwaysAskPolicy object`

              Tool calls require user confirmation before execution.

            - `BetaManagedAgentsAutoPolicy object`

              The server decides each tool call individually: it judges, from the tool, its input, and the session content so far, whether the call is safe to execute or high-risk, and evaluates it to allow when judged safe and to deny when judged high-risk. A call the server cannot reach a judgement on evaluates to ask, or for some causes to deny, for example when the organization is out of credits or has reached a spend limit.

          - `url_sources: BetaManagedAgentsWebFetchURLSources or null`

            Which sources contribute URLs the tool may fetch, always in the object form. Null when not set, which allows every source.

            - `client_tool_results: BetaManagedAgentsWebFetchURLSourceToolFilter or null`

              Which custom tools' results contribute URLs that may be fetched. Null when not set, which allows every custom tool's results.

              - `BetaManagedAgentsWebFetchURLSourceAll object`

                Every URL from this source may be fetched. This is the default.

                - `type: "all"`

              - `BetaManagedAgentsWebFetchURLSourceNone object`

                This source contributes no URLs that may be fetched.

                - `type: "none"`

              - `BetaManagedAgentsWebFetchURLSourceOnly object`

                Only the named tools' results contribute URLs that may be fetched.

                - `type: "only"`

                - `tools: array of BetaManagedAgentsWebFetchURLSourceToolReference`

                  The tools whose results contribute. Between 1 and 128 entries, each with a different name. An empty list is rejected; use "none" to allow no tool's results.

                  - `type: "tool_reference"`

                    Must be "tool_reference".

                  - `name: string`

                    Name of the tool. Compared exactly, so upper and lower case letters are different.

                    minLength: 1, maxLength: 128

              - `BetaManagedAgentsWebFetchURLSourceExcept object`

                Every tool's results contribute URLs that may be fetched, except the named tools' results.

                - `type: "except"`

                - `tools: array of BetaManagedAgentsWebFetchURLSourceToolReference`

                  The tools whose results do not contribute. Between 1 and 128 entries, each with a different name. An empty list is rejected; use "all" to leave out no tool's results.

                  - `type: "tool_reference"`

                    Must be "tool_reference".

                  - `name: string`

                    Name of the tool. Compared exactly, so upper and lower case letters are different.

                    minLength: 1, maxLength: 128

            - `server_tool_results: BetaManagedAgentsWebFetchURLSourceToolFilter or null`

              Which of the web_search and web_fetch tools' results contribute URLs that may be fetched. Null when not set, which allows both.

            - `user_input: BetaManagedAgentsWebFetchURLSourceUserInput or null`

              Whether URLs in the text of user messages may be fetched. Null when not set, which allows them.

              - `BetaManagedAgentsWebFetchURLSourceAll object`

                Every URL from this source may be fetched. This is the default.

              - `BetaManagedAgentsWebFetchURLSourceNone object`

                This source contributes no URLs that may be fetched.

          - `allowed_domains: optional array of string`

          - `blocked_domains: optional array of string`

          - `max_content_tokens: optional number or null`

            format: int32

        - `BetaManagedAgentsWebSearchToolConfig object`

          Configuration for the web_search tool.

          - `type: "web_search"`

          - `enabled: boolean`

          - `name: "web_search"`

          - `permission_policy: BetaManagedAgentsAlwaysAllowPolicy or BetaManagedAgentsAlwaysAskPolicy or BetaManagedAgentsAutoPolicy`

            Permission policy for tool execution.

            - `BetaManagedAgentsAlwaysAllowPolicy object`

              Tool calls are automatically approved without user confirmation.

            - `BetaManagedAgentsAlwaysAskPolicy object`

              Tool calls require user confirmation before execution.

            - `BetaManagedAgentsAutoPolicy object`

              The server decides each tool call individually: it judges, from the tool, its input, and the session content so far, whether the call is safe to execute or high-risk, and evaluates it to allow when judged safe and to deny when judged high-risk. A call the server cannot reach a judgement on evaluates to ask, or for some causes to deny, for example when the organization is out of credits or has reached a spend limit.

          - `allowed_domains: optional array of string`

          - `blocked_domains: optional array of string`

          - `user_location: optional BetaManagedAgentsUserLocation or null`

            Approximate user location for search result localization.

            - `type: "approximate"`

              Location precision. Only "approximate" is supported.

            - `city: optional string or null`

              City name.

              minLength: 1, maxLength: 255

            - `country: optional string or null`

              Two-letter ISO 3166-1 country code, uppercase.

              pattern: ^[A-Z]{2}$

            - `region: optional string or null`

              Region or state name.

              minLength: 1, maxLength: 255

            - `timezone: optional string or null`

              IANA timezone identifier, e.g. "America/Los_Angeles".

              minLength: 1, maxLength: 255

      - `default_config: BetaManagedAgentsAgentToolsetDefaultConfig`

        Resolved default configuration for agent tools.

        - `enabled: boolean`

        - `permission_policy: BetaManagedAgentsAlwaysAllowPolicy or BetaManagedAgentsAlwaysAskPolicy or BetaManagedAgentsAutoPolicy`

          Permission policy for tool execution.

          - `BetaManagedAgentsAlwaysAllowPolicy object`

            Tool calls are automatically approved without user confirmation.

          - `BetaManagedAgentsAlwaysAskPolicy object`

            Tool calls require user confirmation before execution.

          - `BetaManagedAgentsAutoPolicy object`

            The server decides each tool call individually: it judges, from the tool, its input, and the session content so far, whether the call is safe to execute or high-risk, and evaluates it to allow when judged safe and to deny when judged high-risk. A call the server cannot reach a judgement on evaluates to ask, or for some causes to deny, for example when the organization is out of credits or has reached a spend limit.

    - `BetaManagedAgentsMCPToolset object`

      - `type: "mcp_toolset"`

      - `configs: array of BetaManagedAgentsMCPToolConfig`

        - `enabled: boolean`

        - `name: string`

        - `permission_policy: BetaManagedAgentsAlwaysAllowPolicy or BetaManagedAgentsAlwaysAskPolicy or BetaManagedAgentsAutoPolicy`

          Permission policy for tool execution.

          - `BetaManagedAgentsAlwaysAllowPolicy object`

            Tool calls are automatically approved without user confirmation.

          - `BetaManagedAgentsAlwaysAskPolicy object`

            Tool calls require user confirmation before execution.

          - `BetaManagedAgentsAutoPolicy object`

            The server decides each tool call individually: it judges, from the tool, its input, and the session content so far, whether the call is safe to execute or high-risk, and evaluates it to allow when judged safe and to deny when judged high-risk. A call the server cannot reach a judgement on evaluates to ask, or for some causes to deny, for example when the organization is out of credits or has reached a spend limit.

      - `default_config: BetaManagedAgentsMCPToolsetDefaultConfig`

        Resolved default configuration for all tools from an MCP server.

        - `enabled: boolean`

        - `permission_policy: BetaManagedAgentsAlwaysAllowPolicy or BetaManagedAgentsAlwaysAskPolicy or BetaManagedAgentsAutoPolicy`

          Permission policy for tool execution.

          - `BetaManagedAgentsAlwaysAllowPolicy object`

            Tool calls are automatically approved without user confirmation.

          - `BetaManagedAgentsAlwaysAskPolicy object`

            Tool calls require user confirmation before execution.

          - `BetaManagedAgentsAutoPolicy object`

            The server decides each tool call individually: it judges, from the tool, its input, and the session content so far, whether the call is safe to execute or high-risk, and evaluates it to allow when judged safe and to deny when judged high-risk. A call the server cannot reach a judgement on evaluates to ask, or for some causes to deny, for example when the organization is out of credits or has reached a spend limit.

      - `mcp_server_name: string`

    - `BetaManagedAgentsCustomTool object`

      A custom tool as returned in API responses.

      - `type: "custom"`

      - `description: string`

      - `input_schema: BetaManagedAgentsCustomToolInputSchema`

        JSON Schema for custom tool input parameters.

        - `type: "object"`

        - `properties: optional map[unknown] or null`

        - `required: optional array of string or null`

      - `name: string`

      - `permission_policy: optional BetaManagedAgentsAlwaysAllowPolicy or BetaManagedAgentsAlwaysAskPolicy or BetaManagedAgentsAutoPolicy`

        Permission policy for this tool. Can be absent when none was set, which means always_allow.

        - `BetaManagedAgentsAlwaysAllowPolicy object`

          Tool calls are automatically approved without user confirmation.

        - `BetaManagedAgentsAlwaysAskPolicy object`

          Tool calls require user confirmation before execution.

        - `BetaManagedAgentsAutoPolicy object`

          The server decides each tool call individually: it judges, from the tool, its input, and the session content so far, whether the call is safe to execute or high-risk, and evaluates it to allow when judged safe and to deny when judged high-risk. A call the server cannot reach a judgement on evaluates to ask, or for some causes to deny, for example when the organization is out of credits or has reached a spend limit.

    - `BetaManagedAgentsMemoryToolset20261030 object`

      The memory toolset of an agent, with every default filled in.

      - `type: "memory_toolset_20261030"`

      - `configs: array of BetaManagedAgentsMemoryToolConfig`

        The entries the request sent, in its order. Empty if it sent none.

        - `type: BetaManagedAgentsMemoryToolName`

          The same value as `name`.

          - `"memory_list"`

          - `"memory_read"`

          - `"memory_search"`

          - `"memory_write"`

          - `"memory_str_replace"`

          - `"memory_append"`

          - `"memory_delete"`

        - `enabled: boolean`

        - `name: BetaManagedAgentsMemoryToolName`

          Memory tool identifier. `memory_list`, `memory_read` and `memory_search` read. `memory_write`, `memory_str_replace`, `memory_append` and `memory_delete` write.

        - `permission_policy: BetaManagedAgentsAlwaysAllowPolicy or BetaManagedAgentsAlwaysAskPolicy or BetaManagedAgentsAutoPolicy`

          Permission policy for tool execution.

          - `BetaManagedAgentsAlwaysAllowPolicy object`

            Tool calls are automatically approved without user confirmation.

          - `BetaManagedAgentsAlwaysAskPolicy object`

            Tool calls require user confirmation before execution.

          - `BetaManagedAgentsAutoPolicy object`

            The server decides each tool call individually: it judges, from the tool, its input, and the session content so far, whether the call is safe to execute or high-risk, and evaluates it to allow when judged safe and to deny when judged high-risk. A call the server cannot reach a judgement on evaluates to ask, or for some causes to deny, for example when the organization is out of credits or has reached a spend limit.

      - `default_config: BetaManagedAgentsAgentToolsetDefaultConfig`

        Resolved default configuration for agent tools.

  - `updated_at: string`

    When this version was written.

    format: date-time

  - `version: number`

    The agent's current version. Starts at 1 and increments when an update changes the agent.

    format: int32

  - `execution_identity: optional BetaManagedAgentsBedrockExecutionIdentity or null`

    The IAM role that a session of this agent can take when its create-session request names no role (see the text of `execution_identity` on create session), as an object: `{"type": "aws_role", "role_arn": "<role ARN>"}`. This field does not limit the roles of the agent's sessions: a create-session request can name another role. It is not the execution role of the session's sandbox. This field is null only for an agent that was stored with no role, which no request can create.

    - `BetaManagedAgentsAWSRoleExecutionIdentity object`

      An AWS IAM role principal as returned in API responses.

      - `type: "aws_role"`

      - `role_arn: string`

        The IAM role's ARN.

## Example

```bash
curl https://bedrock.$AWS_REGION.amazonaws.com/anthropic/v1/agents/$AGENT_ID \
    -H 'anthropic-version: 2026-10-21' \
    -H 'anthropic-beta: managed-agents-2026-04-01' \
    --aws-sigv4 "aws:amz:$AWS_REGION:bedrock" \
    --user "$AWS_ACCESS_KEY_ID:$AWS_SECRET_ACCESS_KEY" \
    -H "x-amz-security-token: $AWS_SESSION_TOKEN"
```

### Response (200)

```json
{
  "id": "agent_011CZkYpogX7uDKUyvBTophP",
  "archived_at": null,
  "created_at": "2026-03-15T10:00:00Z",
  "created_by": {
    "arn": "arn:aws:iam::111122223333:role/ExampleRole",
    "role_id": "AROAEXAMPLEID",
    "type": "role_actor"
  },
  "description": "A general-purpose starter agent.",
  "mcp_servers": [
    {
      "gateway_arn": "arn:aws:bedrock-agentcore:us-east-1:111122223333:gateway/example-gateway-a1b2c3d4e5",
      "name": "example-mcp",
      "type": "aws_agentcore_gateway"
    }
  ],
  "metadata": {
    "foo": "bar"
  },
  "model": {
    "id": "us.anthropic.claude-sonnet-5-5",
    "effort": {
      "type": "low"
    },
    "inference_geo": "inference_geo",
    "speed": "standard"
  },
  "multiagent": null,
  "name": "My First Agent",
  "resource_arn": null,
  "skills": [
    {
      "path": "/workspace/skills",
      "type": "sandbox_path"
    }
  ],
  "system": "You are a general-purpose agent that can research, write code, run commands, and use connected tools to complete the user's task end to end.",
  "tools": [
    {
      "configs": [],
      "default_config": {
        "enabled": true,
        "permission_policy": {
          "type": "always_ask"
        }
      },
      "type": "agent_toolset_20260401"
    },
    {
      "configs": [],
      "default_config": {
        "enabled": true,
        "permission_policy": {
          "type": "always_ask"
        }
      },
      "mcp_server_name": "example-mcp",
      "type": "mcp_toolset"
    }
  ],
  "type": "agent",
  "updated_at": "2026-03-15T10:00:00Z",
  "version": 1,
  "execution_identity": {
    "role_arn": "arn:aws:iam::111122223333:role/ExampleAgentRole",
    "type": "aws_role"
  }
}
```