---
title: Get Agent
url: https://platform.claude.com/docs/en/api/beta/agents/retrieve
---

# Get Agent

See the [Amazon Bedrock version](/docs/en/api/http/beta/bedrock/agents/retrieve.md) of this page.

**GET** `/v1/agents/{agent_id}`

Get Agent

## Path parameters

- `agent_id: string`

  Unique identifier of the agent to retrieve.

## Query parameters

- `version: optional number`

  Agent version. Omit for the most recent version. Must be at least 1 if specified.

  format: int32

## Headers

- `"anthropic-version": optional string`

  The version of the Claude API you want to use.

  Read more about versioning and our version history [here](https://platform.claude.com/docs/en/api/versioning?sdk=http).

- `"anthropic-beta": optional array of AnthropicBeta`

  This endpoint is in beta: requests must send `managed-agents-2026-04-01` in this header.

  - `string`

  - `"computer-use-2024-10-22"`

  - `"computer-use-2025-01-24"`

  - `"output-128k-2025-02-19"`

  - `"mcp-client-2025-04-04"`

  - `"mcp-client-2025-11-20"`

  - `"dev-full-thinking-2025-05-14"`

  - `"interleaved-thinking-2025-05-14"`

  - `"code-execution-2025-05-22"`

  - `"context-1m-2025-08-07"`

  - `"context-management-2025-06-27"`

  - `"model-context-window-exceeded-2025-08-26"`

  - `"fast-mode-2026-02-01"`

  - `"output-300k-2026-03-24"`

  - `"user-profiles-2026-03-24"`

  - `"user-profiles-2026-08-18"`

  - `"user-profiles-2026-09-04"`

  - `"advisor-tool-2026-03-01"`

  - `"managed-agents-2026-04-01"`

  - `"dreaming-2026-04-21"`

  - `"thinking-token-count-2026-05-13"`

  - `"server-side-fallback-2026-06-01"`

  - `"server-side-fallback-2026-07-01"`

  - `"fallback-credit-2026-06-01"`

  - `"fallback-credit-2026-07-01"`

  - `"agent-memory-2026-07-22"`

  - `"mid-conversation-tool-changes-2026-07-01"`

  - `"compact-2026-01-12"`

  - `"computer-use-2025-11-24"`

  - `"mcp-tunnels-2026-06-22"`

  - `"structured-outputs-2025-11-13"`

  - `"task-budgets-2026-03-13"`

  - `"thinking-display-updates-2026-08-18"`

  - `"mid-conversation-output-config-2026-07-01"`

  - `"thinking-binding-controls-2026-08-01"`

  - `"mid-conversation-system-clear-at-2026-08-21"`

  - `"compact-2026-09-04"`

  - `"inline-tools-2026-09-15"`

  - `"mcp-client-2026-09-15"`

  - `"ce-plugins-2026-09-01"`

  - `"spend-limit-reads-2026-09-26"`

  - `"telemetry-destinations-2026-08-11"`

  - `"webhooks-2026-10-07"`

  - `"admin-user-sign-out-2026-10-08"`

  - `"message-threads-2026-08-12"`

  - `"analytics-usage-cost-2026-08-24"`

  - `"experimental-claude-tag-2026-10-21"`

  - `"admin-ip-allowlist-2026-10-22"`

  - `"ce-claude-code-managed-settings-2026-10-06"`

  - `"ce-connectors-2026-09-16"`

  - `"ce-project-tags-2026-10-09"`

  - `"efs-2026-10-01"`

  - `"google-managed-data-controls-2026-09-01"`

  - `"mcp-client-2026-11-21"`

  - `"platform-efs-attestation-2026-11-05"`

  - `"resumption-2026-10-08"`

  - `"thinking-display-titles-2026-12-01"`

  - `"user-profiles-billing-2026-10-01"`

- `"anthropic-workspace-id": optional string`

  Optional header to select the Workspace for this request. The value is a Workspace ID (for example, `wrkspc_011CZkZaBF1tNoB5wlCeusgy`).

  Only needed for credentials that can act on more than one Workspace. A credential that belongs to a specific Workspace may omit it; if sent, it must match that Workspace.

## Returns

- `BetaManagedAgentsAgent object`

  A Managed Agents `agent`.

  - `type: "agent"`

  - `id: string`

  - `archived_at: string or null`

    When the agent was archived. Null if not archived.

    format: date-time

  - `created_at: string`

    A timestamp in RFC 3339 format

    format: date-time

  - `description: string or null`

  - `execution_identity: BetaManagedAgentsExecutionIdentity`

    Execution principal for runs of this agent. Always present; `{"type": "service_account"}` when runs carry no customer-named principal.

    - `BetaManagedAgentsAWSRoleExecutionIdentity object`

      An AWS IAM role principal as returned in API responses.

      - `type: "aws_role"`

      - `role_arn: string`

        The IAM role's ARN.

    - `BetaManagedAgentsServiceAccountExecutionIdentity object`

      The Anthropic-managed service account as returned in API responses.

      - `type: "service_account"`

  - `mcp_servers: array of BetaManagedAgentsMCPServerURLDefinition`

    - `type: "url"`

    - `name: string`

    - `url: string`

  - `metadata: map[string]`

  - `model: BetaManagedAgentsModelConfig`

    Model identifier and configuration.

    - `id: BetaManagedAgentsModel`

      The model that will power your agent.

      See [models](https://docs.anthropic.com/en/docs/models-overview) for additional details and options.

      - `"claude-opus-5-6"`

        Powerful intelligence for coding, knowledge work, and long-running agents

      - `"claude-sonnet-5-6"`

        Efficient model for coding and agents

      - `"claude-fable-5-2"`

        Built for the most ambitious work in coding, enterprise workflows, and the sciences

      - `"claude-haiku-5-5"`

        Fastest model for high-volume, real-time tasks

      - `"claude-sonnet-5-5"`

        Efficient model for coding and agents

      - `"claude-opus-5-5"`

        Powerful intelligence for coding, knowledge work, and long-running agents

      - `"claude-fable-5-1"`

        Frontier intelligence for ambitious tasks across coding, scientific discovery, and enterprise workflows

      - `"claude-sonnet-5"`

        Efficient model for coding and agents

      - `"claude-fable-5"`

        Next generation of intelligence for the hardest knowledge work and coding problems

      - `"claude-opus-5"`

        Powerful intelligence for long-running agents and coding

      - `"claude-opus-4-8"`

        Powerful intelligence for long-running agents and coding

      - `"claude-opus-4-7"`

        Powerful intelligence for long-running agents and coding

      - `"claude-opus-4-6"`

        Powerful intelligence for long-running agents and coding

      - `"claude-sonnet-4-6"`

        Best combination of speed and intelligence

      - `"claude-haiku-4-5"`

      - `"claude-haiku-4-5-20251001"`

      - `"claude-opus-4-5"`

        **Deprecated**: Will reach end-of-life on January 22, 2027. Please migrate to claude-opus-5-5. Visit https://docs.anthropic.com/en/docs/resources/model-deprecations for more information.

        Powerful intelligence for long-running agents and coding

      - `"claude-opus-4-5-20251101"`

        **Deprecated**: Will reach end-of-life on January 22, 2027. Please migrate to claude-opus-5-5. Visit https://docs.anthropic.com/en/docs/resources/model-deprecations for more information.

        Powerful intelligence for long-running agents and coding

      - `string`

    - `effort: optional BetaManagedAgentsEffortLow or BetaManagedAgentsEffortMedium or BetaManagedAgentsEffortHigh or 2 more`

      How hard Claude works on each inference call. One of `low`, `medium`, `high`, `xhigh`, `max`. Always present; resolved to the per-model default at save time when not supplied.

      - `BetaManagedAgentsEffortLow object`

        Low effort. Favors latency over reasoning depth.

        - `type: "low"`

      - `BetaManagedAgentsEffortMedium object`

        Medium effort. Balances latency and reasoning depth.

        - `type: "medium"`

      - `BetaManagedAgentsEffortHigh object`

        High effort. Favors reasoning depth.

        - `type: "high"`

      - `BetaManagedAgentsEffortXHigh object`

        Extra-high effort. Not all models accept this level.

        - `type: "xhigh"`

      - `BetaManagedAgentsEffortMax object`

        Maximum effort. Favors reasoning depth over latency.

        - `type: "max"`

    - `inference_geo: optional string`

      Geographic region for model inference. When unset, requests fall through to the workspace's default_inference_geo.

    - `speed: optional "standard" or "fast"`

      Inference speed mode. `fast` provides significantly faster output token generation at premium pricing. Defaults to `standard`. Not all models support `fast`; invalid combinations are rejected at create time.

      - `"standard"`

      - `"fast"`

  - `multiagent: BetaManagedAgentsMultiagent or null`

    Multiagent orchestration configuration. Null when the agent is single-threaded.

    - `BetaManagedAgentsMultiagentCoordinator object`

      Resolved coordinator topology with a concrete agent roster.

      - `type: "coordinator"`

      - `agents: array of BetaManagedAgentsAgentReference or BetaManagedAgentsAdvisor`

        Agents the coordinator may spawn as session threads, each resolved to a specific version.

        - `BetaManagedAgentsAgentReference object`

          A resolved agent reference with a concrete version.

          - `type: "agent"`

          - `id: string`

          - `version: number`

            format: int32

        - `BetaManagedAgentsAdvisor object`

          Platform advisor roster entry: a model the session's primary thread may consult mid-turn.

          - `type: "advisor"`

          - `model: string`

            The advisor model id.

    - `BetaManagedAgentsMultiagent20261001 object`

      Resolved multiagent configuration with three members, each enabled or disabled on its own.

      - `type: "multiagent_20261001"`

      - `advisor: BetaManagedAgentsMultiagentAdvisor`

        Whether the session's primary thread can consult an advisor model.

        - `BetaManagedAgentsMultiagentAdvisorEnabled object`

          The session's primary thread can consult `model` mid-turn.

          - `type: "enabled"`

          - `model: string`

            The advisor model id.

        - `BetaManagedAgentsMultiagentAdvisorDisabled object`

          The agent has no advisor.

          - `type: "disabled"`

      - `subagents: BetaManagedAgentsMultiagentSubagents`

        Whether the agent can spawn session threads.

        - `BetaManagedAgentsMultiagentSubagentsEnabled object`

          The agent can spawn session threads.

          - `type: "enabled"`

          - `inline_agents: BetaManagedAgentsMultiagentInlineAgents`

            Whether the agent can define inline agents, which are not saved, when it spawns session threads.

            - `BetaManagedAgentsMultiagentInlineAgentsEnabled object`

              The agent can define inline agents.

              - `type: "enabled"`

            - `BetaManagedAgentsMultiagentInlineAgentsDisabled object`

              The agent cannot define inline agents.

              - `type: "disabled"`

          - `predefined_agents: array of BetaManagedAgentsAgentReference`

            Predefined agents, which are saved agents that this agent can spawn as session threads, each resolved to a specific version.

            - `type: "agent"`

            - `id: string`

            - `version: number`

              format: int32

        - `BetaManagedAgentsMultiagentSubagentsDisabled object`

          The agent cannot spawn session threads.

          - `type: "disabled"`

      - `workflows: BetaManagedAgentsMultiagentWorkflows`

        Whether the agent can start workflow runs.

        - `BetaManagedAgentsMultiagentWorkflowsEnabled object`

          The agent can start workflow runs.

          - `type: "enabled"`

          - `inline_agents: BetaManagedAgentsMultiagentInlineAgents`

            Whether a run's plan can define inline agents, which are not saved.

          - `predefined_agents: array of BetaManagedAgentsAgentReference`

            Predefined agents, which are saved agents that a run's plan can use, each resolved to a specific version.

            - `type: "agent"`

            - `id: string`

            - `version: number`

              format: int32

        - `BetaManagedAgentsMultiagentWorkflowsDisabled object`

          The agent cannot start workflow runs.

          - `type: "disabled"`

  - `name: string`

  - `skills: array of BetaManagedAgentsAnthropicSkill or BetaManagedAgentsCustomSkill`

    - `BetaManagedAgentsAnthropicSkill object`

      A resolved Anthropic-managed skill.

      - `type: "anthropic"`

      - `skill_id: string`

      - `version: string`

    - `BetaManagedAgentsCustomSkill object`

      A resolved user-created custom skill.

      - `type: "custom"`

      - `skill_id: string`

      - `version: string`

  - `system: string or null`

  - `tools: array of BetaManagedAgentsAgentToolset20260401 or BetaManagedAgentsMCPToolset or BetaManagedAgentsCustomTool`

    - `BetaManagedAgentsAgentToolset20260401 object`

      - `type: "agent_toolset_20260401"`

      - `configs: array of BetaManagedAgentsAgentToolConfig`

        - `BetaManagedAgentsBashToolConfig object`

          Configuration for the bash tool.

          - `type: "bash"`

          - `enabled: boolean`

          - `name: "bash"`

          - `permission_policy: BetaManagedAgentsAlwaysAllowPolicy or BetaManagedAgentsAlwaysAskPolicy or BetaManagedAgentsAutoPolicy`

            Permission policy for tool execution.

            - `BetaManagedAgentsAlwaysAllowPolicy object`

              Tool calls are automatically approved without user confirmation.

              - `type: "always_allow"`

            - `BetaManagedAgentsAlwaysAskPolicy object`

              Tool calls require user confirmation before execution.

              - `type: "always_ask"`

            - `BetaManagedAgentsAutoPolicy object`

              The server decides each tool call individually: it judges, from the tool, its input, and the session content so far, whether the call is safe to execute or high-risk, and evaluates it to allow when judged safe and to deny when judged high-risk. A call the server cannot reach a judgement on evaluates to ask, or for some causes to deny, for example when the organization is out of credits or has reached a spend limit.

              - `type: "auto"`

        - `BetaManagedAgentsEditToolConfig object`

          Configuration for the edit tool.

          - `type: "edit"`

          - `enabled: boolean`

          - `name: "edit"`

          - `permission_policy: BetaManagedAgentsAlwaysAllowPolicy or BetaManagedAgentsAlwaysAskPolicy or BetaManagedAgentsAutoPolicy`

            Permission policy for tool execution.

            - `BetaManagedAgentsAlwaysAllowPolicy object`

              Tool calls are automatically approved without user confirmation.

            - `BetaManagedAgentsAlwaysAskPolicy object`

              Tool calls require user confirmation before execution.

            - `BetaManagedAgentsAutoPolicy object`

              The server decides each tool call individually: it judges, from the tool, its input, and the session content so far, whether the call is safe to execute or high-risk, and evaluates it to allow when judged safe and to deny when judged high-risk. A call the server cannot reach a judgement on evaluates to ask, or for some causes to deny, for example when the organization is out of credits or has reached a spend limit.

        - `BetaManagedAgentsReadToolConfig object`

          Configuration for the read tool.

          - `type: "read"`

          - `enabled: boolean`

          - `name: "read"`

          - `permission_policy: BetaManagedAgentsAlwaysAllowPolicy or BetaManagedAgentsAlwaysAskPolicy or BetaManagedAgentsAutoPolicy`

            Permission policy for tool execution.

            - `BetaManagedAgentsAlwaysAllowPolicy object`

              Tool calls are automatically approved without user confirmation.

            - `BetaManagedAgentsAlwaysAskPolicy object`

              Tool calls require user confirmation before execution.

            - `BetaManagedAgentsAutoPolicy object`

              The server decides each tool call individually: it judges, from the tool, its input, and the session content so far, whether the call is safe to execute or high-risk, and evaluates it to allow when judged safe and to deny when judged high-risk. A call the server cannot reach a judgement on evaluates to ask, or for some causes to deny, for example when the organization is out of credits or has reached a spend limit.

        - `BetaManagedAgentsWriteToolConfig object`

          Configuration for the write tool.

          - `type: "write"`

          - `enabled: boolean`

          - `name: "write"`

          - `permission_policy: BetaManagedAgentsAlwaysAllowPolicy or BetaManagedAgentsAlwaysAskPolicy or BetaManagedAgentsAutoPolicy`

            Permission policy for tool execution.

            - `BetaManagedAgentsAlwaysAllowPolicy object`

              Tool calls are automatically approved without user confirmation.

            - `BetaManagedAgentsAlwaysAskPolicy object`

              Tool calls require user confirmation before execution.

            - `BetaManagedAgentsAutoPolicy object`

              The server decides each tool call individually: it judges, from the tool, its input, and the session content so far, whether the call is safe to execute or high-risk, and evaluates it to allow when judged safe and to deny when judged high-risk. A call the server cannot reach a judgement on evaluates to ask, or for some causes to deny, for example when the organization is out of credits or has reached a spend limit.

        - `BetaManagedAgentsGlobToolConfig object`

          Configuration for the glob tool.

          - `type: "glob"`

          - `enabled: boolean`

          - `name: "glob"`

          - `permission_policy: BetaManagedAgentsAlwaysAllowPolicy or BetaManagedAgentsAlwaysAskPolicy or BetaManagedAgentsAutoPolicy`

            Permission policy for tool execution.

            - `BetaManagedAgentsAlwaysAllowPolicy object`

              Tool calls are automatically approved without user confirmation.

            - `BetaManagedAgentsAlwaysAskPolicy object`

              Tool calls require user confirmation before execution.

            - `BetaManagedAgentsAutoPolicy object`

              The server decides each tool call individually: it judges, from the tool, its input, and the session content so far, whether the call is safe to execute or high-risk, and evaluates it to allow when judged safe and to deny when judged high-risk. A call the server cannot reach a judgement on evaluates to ask, or for some causes to deny, for example when the organization is out of credits or has reached a spend limit.

        - `BetaManagedAgentsGrepToolConfig object`

          Configuration for the grep tool.

          - `type: "grep"`

          - `enabled: boolean`

          - `name: "grep"`

          - `permission_policy: BetaManagedAgentsAlwaysAllowPolicy or BetaManagedAgentsAlwaysAskPolicy or BetaManagedAgentsAutoPolicy`

            Permission policy for tool execution.

            - `BetaManagedAgentsAlwaysAllowPolicy object`

              Tool calls are automatically approved without user confirmation.

            - `BetaManagedAgentsAlwaysAskPolicy object`

              Tool calls require user confirmation before execution.

            - `BetaManagedAgentsAutoPolicy object`

              The server decides each tool call individually: it judges, from the tool, its input, and the session content so far, whether the call is safe to execute or high-risk, and evaluates it to allow when judged safe and to deny when judged high-risk. A call the server cannot reach a judgement on evaluates to ask, or for some causes to deny, for example when the organization is out of credits or has reached a spend limit.

        - `BetaManagedAgentsWebFetchToolConfig object`

          Configuration for the web_fetch tool.

          - `type: "web_fetch"`

          - `enabled: boolean`

          - `name: "web_fetch"`

          - `permission_policy: BetaManagedAgentsAlwaysAllowPolicy or BetaManagedAgentsAlwaysAskPolicy or BetaManagedAgentsAutoPolicy`

            Permission policy for tool execution.

            - `BetaManagedAgentsAlwaysAllowPolicy object`

              Tool calls are automatically approved without user confirmation.

            - `BetaManagedAgentsAlwaysAskPolicy object`

              Tool calls require user confirmation before execution.

            - `BetaManagedAgentsAutoPolicy object`

              The server decides each tool call individually: it judges, from the tool, its input, and the session content so far, whether the call is safe to execute or high-risk, and evaluates it to allow when judged safe and to deny when judged high-risk. A call the server cannot reach a judgement on evaluates to ask, or for some causes to deny, for example when the organization is out of credits or has reached a spend limit.

          - `url_sources: BetaManagedAgentsWebFetchURLSources or null`

            Which sources contribute URLs the tool may fetch, always in the object form. Null when not set, which allows every source.

            - `client_tool_results: BetaManagedAgentsWebFetchURLSourceToolFilter or null`

              Which custom tools' results contribute URLs that may be fetched. Null when not set, which allows every custom tool's results.

              - `BetaManagedAgentsWebFetchURLSourceAll object`

                Every URL from this source may be fetched. This is the default.

                - `type: "all"`

              - `BetaManagedAgentsWebFetchURLSourceNone object`

                This source contributes no URLs that may be fetched.

                - `type: "none"`

              - `BetaManagedAgentsWebFetchURLSourceOnly object`

                Only the named tools' results contribute URLs that may be fetched.

                - `type: "only"`

                - `tools: array of BetaManagedAgentsWebFetchURLSourceToolReference`

                  The tools whose results contribute. Between 1 and 128 entries, each with a different name. An empty list is rejected; use "none" to allow no tool's results.

                  - `type: "tool_reference"`

                    Must be "tool_reference".

                  - `name: string`

                    Name of the tool. Compared exactly, so upper and lower case letters are different.

                    minLength: 1, maxLength: 128

              - `BetaManagedAgentsWebFetchURLSourceExcept object`

                Every tool's results contribute URLs that may be fetched, except the named tools' results.

                - `type: "except"`

                - `tools: array of BetaManagedAgentsWebFetchURLSourceToolReference`

                  The tools whose results do not contribute. Between 1 and 128 entries, each with a different name. An empty list is rejected; use "all" to leave out no tool's results.

                  - `type: "tool_reference"`

                    Must be "tool_reference".

                  - `name: string`

                    Name of the tool. Compared exactly, so upper and lower case letters are different.

                    minLength: 1, maxLength: 128

            - `server_tool_results: BetaManagedAgentsWebFetchURLSourceToolFilter or null`

              Which of the web_search and web_fetch tools' results contribute URLs that may be fetched. Null when not set, which allows both.

            - `user_input: BetaManagedAgentsWebFetchURLSourceUserInput or null`

              Whether URLs in the text of user messages may be fetched. Null when not set, which allows them.

              - `BetaManagedAgentsWebFetchURLSourceAll object`

                Every URL from this source may be fetched. This is the default.

              - `BetaManagedAgentsWebFetchURLSourceNone object`

                This source contributes no URLs that may be fetched.

          - `allowed_domains: optional array of string`

          - `blocked_domains: optional array of string`

          - `max_content_tokens: optional number or null`

            format: int32

        - `BetaManagedAgentsWebSearchToolConfig object`

          Configuration for the web_search tool.

          - `type: "web_search"`

          - `enabled: boolean`

          - `name: "web_search"`

          - `permission_policy: BetaManagedAgentsAlwaysAllowPolicy or BetaManagedAgentsAlwaysAskPolicy or BetaManagedAgentsAutoPolicy`

            Permission policy for tool execution.

            - `BetaManagedAgentsAlwaysAllowPolicy object`

              Tool calls are automatically approved without user confirmation.

            - `BetaManagedAgentsAlwaysAskPolicy object`

              Tool calls require user confirmation before execution.

            - `BetaManagedAgentsAutoPolicy object`

              The server decides each tool call individually: it judges, from the tool, its input, and the session content so far, whether the call is safe to execute or high-risk, and evaluates it to allow when judged safe and to deny when judged high-risk. A call the server cannot reach a judgement on evaluates to ask, or for some causes to deny, for example when the organization is out of credits or has reached a spend limit.

          - `allowed_domains: optional array of string`

          - `blocked_domains: optional array of string`

          - `user_location: optional BetaManagedAgentsUserLocation or null`

            Approximate user location for search result localization.

            - `type: "approximate"`

              Location precision. Only "approximate" is supported.

            - `city: optional string or null`

              City name.

              minLength: 1, maxLength: 255

            - `country: optional string or null`

              Two-letter ISO 3166-1 country code, uppercase.

              pattern: ^[A-Z]{2}$

            - `region: optional string or null`

              Region or state name.

              minLength: 1, maxLength: 255

            - `timezone: optional string or null`

              IANA timezone identifier, e.g. "America/Los_Angeles".

              minLength: 1, maxLength: 255

      - `default_config: BetaManagedAgentsAgentToolsetDefaultConfig`

        Resolved default configuration for agent tools.

        - `enabled: boolean`

        - `permission_policy: BetaManagedAgentsAlwaysAllowPolicy or BetaManagedAgentsAlwaysAskPolicy or BetaManagedAgentsAutoPolicy`

          Permission policy for tool execution.

          - `BetaManagedAgentsAlwaysAllowPolicy object`

            Tool calls are automatically approved without user confirmation.

          - `BetaManagedAgentsAlwaysAskPolicy object`

            Tool calls require user confirmation before execution.

          - `BetaManagedAgentsAutoPolicy object`

            The server decides each tool call individually: it judges, from the tool, its input, and the session content so far, whether the call is safe to execute or high-risk, and evaluates it to allow when judged safe and to deny when judged high-risk. A call the server cannot reach a judgement on evaluates to ask, or for some causes to deny, for example when the organization is out of credits or has reached a spend limit.

    - `BetaManagedAgentsMCPToolset object`

      - `type: "mcp_toolset"`

      - `configs: array of BetaManagedAgentsMCPToolConfig`

        - `enabled: boolean`

        - `name: string`

        - `permission_policy: BetaManagedAgentsAlwaysAllowPolicy or BetaManagedAgentsAlwaysAskPolicy or BetaManagedAgentsAutoPolicy`

          Permission policy for tool execution.

          - `BetaManagedAgentsAlwaysAllowPolicy object`

            Tool calls are automatically approved without user confirmation.

          - `BetaManagedAgentsAlwaysAskPolicy object`

            Tool calls require user confirmation before execution.

          - `BetaManagedAgentsAutoPolicy object`

            The server decides each tool call individually: it judges, from the tool, its input, and the session content so far, whether the call is safe to execute or high-risk, and evaluates it to allow when judged safe and to deny when judged high-risk. A call the server cannot reach a judgement on evaluates to ask, or for some causes to deny, for example when the organization is out of credits or has reached a spend limit.

      - `default_config: BetaManagedAgentsMCPToolsetDefaultConfig`

        Resolved default configuration for all tools from an MCP server.

        - `enabled: boolean`

        - `permission_policy: BetaManagedAgentsAlwaysAllowPolicy or BetaManagedAgentsAlwaysAskPolicy or BetaManagedAgentsAutoPolicy`

          Permission policy for tool execution.

          - `BetaManagedAgentsAlwaysAllowPolicy object`

            Tool calls are automatically approved without user confirmation.

          - `BetaManagedAgentsAlwaysAskPolicy object`

            Tool calls require user confirmation before execution.

          - `BetaManagedAgentsAutoPolicy object`

            The server decides each tool call individually: it judges, from the tool, its input, and the session content so far, whether the call is safe to execute or high-risk, and evaluates it to allow when judged safe and to deny when judged high-risk. A call the server cannot reach a judgement on evaluates to ask, or for some causes to deny, for example when the organization is out of credits or has reached a spend limit.

      - `mcp_server_name: string`

    - `BetaManagedAgentsCustomTool object`

      A custom tool as returned in API responses.

      - `type: "custom"`

      - `description: string`

      - `input_schema: BetaManagedAgentsCustomToolInputSchema`

        JSON Schema for custom tool input parameters.

        - `type: "object"`

        - `properties: optional map[unknown] or null`

        - `required: optional array of string or null`

      - `name: string`

      - `permission_policy: optional BetaManagedAgentsAlwaysAllowPolicy or BetaManagedAgentsAlwaysAskPolicy or BetaManagedAgentsAutoPolicy`

        Permission policy for this tool. Can be absent when none was set, which means always_allow.

        - `BetaManagedAgentsAlwaysAllowPolicy object`

          Tool calls are automatically approved without user confirmation.

        - `BetaManagedAgentsAlwaysAskPolicy object`

          Tool calls require user confirmation before execution.

        - `BetaManagedAgentsAutoPolicy object`

          The server decides each tool call individually: it judges, from the tool, its input, and the session content so far, whether the call is safe to execute or high-risk, and evaluates it to allow when judged safe and to deny when judged high-risk. A call the server cannot reach a judgement on evaluates to ask, or for some causes to deny, for example when the organization is out of credits or has reached a spend limit.

  - `updated_at: string`

    A timestamp in RFC 3339 format

    format: date-time

  - `version: number`

    The agent's current version. Starts at 1 and increments when the agent is modified.

    format: int32

## Example

```bash
curl https://api.anthropic.com/v1/agents/$AGENT_ID \
    -H 'anthropic-version: 2026-10-21' \
    -H 'anthropic-beta: managed-agents-2026-04-01' \
    -H "Authorization: Bearer $ANTHROPIC_API_KEY"
```

### Response (200)

```json
{
  "id": "agent_011CZkYpogX7uDKUyvBTophP",
  "archived_at": null,
  "created_at": "2026-03-15T10:00:00Z",
  "description": "A general-purpose starter agent.",
  "execution_identity": {
    "type": "service_account"
  },
  "mcp_servers": [
    {
      "name": "example-mcp",
      "type": "url",
      "url": "https://example-server.modelcontextprotocol.io/sse"
    }
  ],
  "metadata": {
    "foo": "bar"
  },
  "model": {
    "id": "claude-opus-5-5",
    "effort": {
      "type": "low"
    },
    "inference_geo": "inference_geo",
    "speed": "standard"
  },
  "multiagent": null,
  "name": "My First Agent",
  "skills": [
    {
      "skill_id": "xlsx",
      "type": "anthropic",
      "version": "1"
    },
    {
      "skill_id": "skill_011CZkZFNu9hAbo3jZPRgTmx",
      "type": "custom",
      "version": "2"
    }
  ],
  "system": "You are a general-purpose agent that can research, write code, run commands, and use connected tools to complete the user's task end to end.",
  "tools": [
    {
      "configs": [],
      "default_config": {
        "enabled": true,
        "permission_policy": {
          "type": "always_ask"
        }
      },
      "type": "agent_toolset_20260401"
    }
  ],
  "type": "agent",
  "updated_at": "2026-03-15T10:00:00Z",
  "version": 1
}
```

## Example (Claude Platform on AWS)

```bash
curl https://aws-external-anthropic.$AWS_REGION.api.aws/v1/agents/$AGENT_ID \
    -H 'anthropic-version: 2026-10-21' \
    -H 'anthropic-beta: managed-agents-2026-04-01' \
    --aws-sigv4 "aws:amz:$AWS_REGION:aws-external-anthropic" \
    --user "$AWS_ACCESS_KEY_ID:$AWS_SECRET_ACCESS_KEY" \
    -H "x-amz-security-token: $AWS_SESSION_TOKEN" \
    -H "anthropic-workspace-id: $ANTHROPIC_AWS_WORKSPACE_ID"
```

## Example (Google Cloud, Anthropic managed)

```bash
curl https://claude.googleapis.com/v1/projects/$ANTHROPIC_GOOGLE_CLOUD_PROJECT/locations/global/workspaces/$ANTHROPIC_GOOGLE_CLOUD_WORKSPACE_ID/invoke/v1/agents/$AGENT_ID \
    -H 'anthropic-version: 2026-10-21' \
    -H 'anthropic-beta: managed-agents-2026-04-01' \
    -H "Authorization: Bearer $(gcloud auth application-default print-access-token)"
```