---
title: Get Artifact Activity
url: https://platform.claude.com/docs/en/api/beta/organization/analytics/artifacts/list
---

# Get Artifact Activity

**GET** `/v1/organizations/analytics/artifacts`

Get artifact-creation activity for a given day, broken out by MIME type.

Returns the full (`artifact_type`, `is_shared`) cube for the organization;
`next_page` is null except for grouped queries, which paginate. The cube
can be broken out per product, per member, or per RBAC group via
`group_by[]`, and scoped via `filter[]`. Requires an API key with the
`read:analytics` scope.

## Query parameters

- `date: string`

  UTC date in YYYY-MM-DD format. The day to get artifact activity for. Data is typically available with a 1-day lag (varies by query; the error for a too-recent date names the latest available day) and may be revised by a few percent over the following days. No earlier than 2026-01-01.

  format: date

- `"filter[]": optional array of string`

  Filters as `dimension:value`, e.g. `filter[]=rbac_group_id:{id}`. Repeat the param for OR within a dimension and across dimensions for AND. Supported dimensions on this endpoint: `artifact_type`, `is_shared`, `product`, `rbac_group_id`, `user_id`. Value forms: `artifact_type` is a canonical artifact MIME type (e.g. `text/markdown`) or `other`; `is_shared` is `true` or `false`; `product` is `chat_cowork_unified`, `chat`, `claude_code`, or `cowork` (the surfaces that create artifacts); `rbac_group_id` takes the tagged id (`rbac_group_...`, as emitted in responses and by the spend-limits API) or a bare group UUID, and matches users who held the group at any point during each covered UTC day (time-of-usage attribution); `user_id` takes a tagged user id (`user_...`), as emitted in responses. An unsupported dimension returns 400. At most 100 entries. `chat_cowork_unified` is accepted as a `product` value only where Chat and Cowork unified is available.

  maxItems: 100

- `"group_by[]": optional array of BetaAnalyticsArtifactGroupBy`

  Dimensions to break results out by: `product`, `user_id` and/or `rbac_group_id`. The ungrouped artifact-type cube is finite and returned in full; grouped queries multiply the cube and paginate via `next_page`. `product` takes the values `chat_cowork_unified`, `chat`, `claude_code`, or `cowork` (the surfaces that create artifacts). `rbac_group_id` attributes a user to every group they held at any point during the requested UTC day, so grouped rows are not an exclusive partition. At most 100 entries.

  maxItems: 100

  - `"product"`

  - `"rbac_group_id"`

  - `"user_id"`

- `limit: optional number`

  Maximum rows to return (1-1000, default 100). The ungrouped artifact-type cube is finite and returned in full; `limit` is the page size only when `group_by[]` multiplies the cube.

  minimum: 1, maximum: 1000

- `page: optional string`

  Opaque cursor from a previous response's `next_page` field. Only valid with `group_by[]` — the ungrouped cube is never paginated.

## Headers

- `"anthropic-version": optional string`

  The version of the Claude API you want to use.

  Read more about versioning and our version history [here](https://platform.claude.com/docs/en/api/versioning?sdk=http).

## Returns

- `data: array of BetaAnalyticsArtifactActivity`

  - `artifact_type: string`

    Canonical artifact MIME type (e.g. `text/markdown`, `application/vnd.ant.react`, `image/svg+xml`), or `other`. Claude Code and Cowork artifacts report as `text/html`.

  - `artifacts_created_count: number`

    Number of artifacts created in this bucket on the requested day

  - `distinct_user_count: number`

    Number of distinct users who created artifacts in this bucket on the requested day

  - `is_shared: boolean`

    Whether the artifacts in this bucket have ever been shared (a Claude Code / Cowork artifact is shared once anyone beyond its creator may open it: named members, the whole organization, or anyone with the link).

  - `published_artifacts_created_count: number`

    Number of those artifacts that have been published (for Claude Code / Cowork artifacts: open to anyone with the link); never exceeds `artifacts_created_count`

  - `product: optional string or null`

    Product that produced this row's activity: one of `chat`, `claude_code`, `cowork`, `office_agent`, or `chat_cowork_unified` (Chat and Cowork unified). These are the canonical Cost & Usage product names; an `office_agent` row's per-surface breakdown is in its `office_metrics`. On `/plugins` only `cowork`, `claude_code` and `chat_cowork_unified` occur (the only surfaces with plugin attribution); on `/artifacts` only `chat`, `claude_code`, `cowork` and `chat_cowork_unified` occur (the surfaces that create artifacts); `/apps/chat/projects` does not support the product dimension (a `product` entry in `group_by[]` or `filter[]` there is rejected). Present only when the request grouped by `product`.

  - `rbac_group_id: optional string or null`

    Tagged RBAC group identifier (`rbac_group_...`), matching the spend-limits API spelling. Present only when the request grouped by `rbac_group_id`.

  - `rbac_group_name: optional string or null`

    Resolved RBAC group display name, alongside `rbac_group_id` when name resolution is available. Null if the group has been deleted or its name could not be resolved; `rbac_group_id` remains the stable key.

  - `user_id: optional string or null`

    Tagged user identifier (e.g. `user_...`). Present only when the request grouped by `user_id`.

- `next_page: string or null`

  Cursor for the next page of a grouped query; always null for the ungrouped artifact-type cube, which is returned in full.

## Example

```bash
curl -G https://api.anthropic.com/v1/organizations/analytics/artifacts \
    -H 'anthropic-version: 2026-10-21' \
    -H "Authorization: Bearer $ANTHROPIC_API_KEY" \
    -d 'date=2026-09-01'
```

### Response (200)

```json
{
  "data": [
    {
      "artifact_type": "artifact_type",
      "artifacts_created_count": 0,
      "distinct_user_count": 0,
      "is_shared": true,
      "published_artifacts_created_count": 0,
      "product": "product",
      "rbac_group_id": "rbac_group_id",
      "rbac_group_name": "rbac_group_name",
      "user_id": "user_id"
    }
  ],
  "next_page": "next_page"
}
```