---
title: Get Bundle
url: https://platform.claude.com/docs/en/api/beta/organization/claude_tag/bundles/retrieve
---

# Get Bundle

**GET** `/v1/organizations/claude_tag/bundles/{bundle_id}`

Get one Bundle. What the Bundle grants is not returned. Get Bundle Plugins, Get Bundle Repositories, List Bundle Credentials, and List Bundle Domains return its Plugins, repositories, credentials (without any secret), and domains.

## Path parameters

- `bundle_id: string`

  The Bundle's identifier, starting with `capp_`.

## Headers

- `"anthropic-version": optional string`

  The version of the Claude API you want to use.

  Read more about versioning and our version history [here](https://platform.claude.com/docs/en/api/versioning?sdk=http).

- `"anthropic-beta": optional array of AnthropicBeta`

  This endpoint is in beta: requests must send `experimental-claude-tag-2026-10-21` in this header.

  - `string`

  - `"computer-use-2024-10-22"`

  - `"computer-use-2025-01-24"`

  - `"output-128k-2025-02-19"`

  - `"mcp-client-2025-04-04"`

  - `"mcp-client-2025-11-20"`

  - `"dev-full-thinking-2025-05-14"`

  - `"interleaved-thinking-2025-05-14"`

  - `"code-execution-2025-05-22"`

  - `"context-1m-2025-08-07"`

  - `"context-management-2025-06-27"`

  - `"model-context-window-exceeded-2025-08-26"`

  - `"fast-mode-2026-02-01"`

  - `"output-300k-2026-03-24"`

  - `"user-profiles-2026-03-24"`

  - `"user-profiles-2026-08-18"`

  - `"user-profiles-2026-09-04"`

  - `"advisor-tool-2026-03-01"`

  - `"managed-agents-2026-04-01"`

  - `"dreaming-2026-04-21"`

  - `"thinking-token-count-2026-05-13"`

  - `"server-side-fallback-2026-06-01"`

  - `"server-side-fallback-2026-07-01"`

  - `"fallback-credit-2026-06-01"`

  - `"fallback-credit-2026-07-01"`

  - `"agent-memory-2026-07-22"`

  - `"mid-conversation-tool-changes-2026-07-01"`

  - `"compact-2026-01-12"`

  - `"computer-use-2025-11-24"`

  - `"mcp-tunnels-2026-06-22"`

  - `"structured-outputs-2025-11-13"`

  - `"task-budgets-2026-03-13"`

  - `"thinking-display-updates-2026-08-18"`

  - `"mid-conversation-output-config-2026-07-01"`

  - `"thinking-binding-controls-2026-08-01"`

  - `"mid-conversation-system-clear-at-2026-08-21"`

  - `"compact-2026-09-04"`

  - `"inline-tools-2026-09-15"`

  - `"mcp-client-2026-09-15"`

  - `"ce-plugins-2026-09-01"`

  - `"spend-limit-reads-2026-09-26"`

  - `"telemetry-destinations-2026-08-11"`

  - `"webhooks-2026-10-07"`

  - `"admin-user-sign-out-2026-10-08"`

  - `"message-threads-2026-08-12"`

  - `"analytics-usage-cost-2026-08-24"`

  - `"experimental-claude-tag-2026-10-21"`

  - `"admin-ip-allowlist-2026-10-22"`

  - `"ce-claude-code-managed-settings-2026-10-06"`

  - `"ce-connectors-2026-09-16"`

  - `"ce-project-tags-2026-10-09"`

  - `"efs-2026-10-01"`

  - `"google-managed-data-controls-2026-09-01"`

  - `"mcp-client-2026-11-21"`

  - `"platform-efs-attestation-2026-11-05"`

  - `"resumption-2026-10-08"`

  - `"thinking-display-titles-2026-12-01"`

  - `"user-profiles-billing-2026-10-01"`

## Returns

- `BetaClaudeTagBundle object`

  A named set of access that Claude can use in a Slack channel or a Slack workspace: connectors, Plugins, repositories, credentials, and domains. You can create and edit a Bundle in claude.ai or through this API. You can change its connectors or delete the Bundle only in claude.ai.

  - `type: "bundle"`

  - `id: string`

    The Bundle's identifier. Starts with `capp_`.

  - `created_at: string`

    Time the Bundle was created.

    format: date-time

  - `description: string or null`

    What the Bundle is for. Null when it has none.

  - `display_name: string`

    The Bundle's name. Always set.

  - `instructions: string or null`

    Instructions for Claude, added to the instructions of every session that can use the Bundle. Null when it has none.

  - `updated_at: string`

    Time of the last change to the Bundle.

    format: date-time

## Errors

Any method can also return the general [HTTP errors](https://platform.claude.com/docs/en/api/errors?sdk=http).

Each code below is the value of `error.details.error_code` in the response body.

- `api_key_scope_missing` (HTTP status 403)

  The API key lacks the scope the request needs: `read:claude_tag` for a read, `write:claude_tag` for a change.

- `claude_tag_writes_not_enabled` (HTTP status 403)

  Changes through the Claude Tag API are not enabled for the organization.

- `compliance_configuration_restricted` (HTTP status 403)

  The organization's compliance configuration does not let Claude Tag store anything new.

- `organization_level_scoped_api_key_required` (HTTP status 403)

  The credential is not a scoped API key that is bound at the organization level.

## Example

```bash
curl https://api.anthropic.com/v1/organizations/claude_tag/bundles/$BUNDLE_ID \
    -H 'anthropic-version: 2026-10-21' \
    -H 'anthropic-beta: experimental-claude-tag-2026-10-21' \
    -H "Authorization: Bearer $ANTHROPIC_API_KEY"
```

### Response (200)

```json
{
  "id": "id",
  "created_at": "2019-12-27T18:11:19.117Z",
  "description": "description",
  "display_name": "display_name",
  "instructions": "instructions",
  "type": "bundle",
  "updated_at": "2019-12-27T18:11:19.117Z"
}
```