---
title: Get Bundle Credential
url: https://platform.claude.com/docs/en/api/beta/organization/claude_tag/bundles/credentials/retrieve
---

# Get Bundle Credential

**GET** `/v1/organizations/claude_tag/bundles/{bundle_id}/credentials/{credential_id}`

Get one credential of a Bundle. No secret is returned.

## Path parameters

- `bundle_id: string`

  The Bundle's identifier, starting with `capp_`.

- `credential_id: string`

  The credential's identifier, starting with `apc_`.

## Headers

- `"anthropic-version": optional string`

  The version of the Claude API you want to use.

  Read more about versioning and our version history [here](https://platform.claude.com/docs/en/api/versioning?sdk=http).

- `"anthropic-beta": optional array of AnthropicBeta`

  This endpoint is in beta: requests must send `experimental-claude-tag-2026-10-21` in this header.

  - `string`

  - `"computer-use-2024-10-22"`

  - `"computer-use-2025-01-24"`

  - `"output-128k-2025-02-19"`

  - `"mcp-client-2025-04-04"`

  - `"mcp-client-2025-11-20"`

  - `"dev-full-thinking-2025-05-14"`

  - `"interleaved-thinking-2025-05-14"`

  - `"code-execution-2025-05-22"`

  - `"context-1m-2025-08-07"`

  - `"context-management-2025-06-27"`

  - `"model-context-window-exceeded-2025-08-26"`

  - `"fast-mode-2026-02-01"`

  - `"output-300k-2026-03-24"`

  - `"user-profiles-2026-03-24"`

  - `"user-profiles-2026-08-18"`

  - `"user-profiles-2026-09-04"`

  - `"advisor-tool-2026-03-01"`

  - `"managed-agents-2026-04-01"`

  - `"dreaming-2026-04-21"`

  - `"thinking-token-count-2026-05-13"`

  - `"server-side-fallback-2026-06-01"`

  - `"server-side-fallback-2026-07-01"`

  - `"fallback-credit-2026-06-01"`

  - `"fallback-credit-2026-07-01"`

  - `"agent-memory-2026-07-22"`

  - `"mid-conversation-tool-changes-2026-07-01"`

  - `"compact-2026-01-12"`

  - `"computer-use-2025-11-24"`

  - `"mcp-tunnels-2026-06-22"`

  - `"structured-outputs-2025-11-13"`

  - `"task-budgets-2026-03-13"`

  - `"thinking-display-updates-2026-08-18"`

  - `"mid-conversation-output-config-2026-07-01"`

  - `"thinking-binding-controls-2026-08-01"`

  - `"mid-conversation-system-clear-at-2026-08-21"`

  - `"compact-2026-09-04"`

  - `"inline-tools-2026-09-15"`

  - `"mcp-client-2026-09-15"`

  - `"ce-plugins-2026-09-01"`

  - `"spend-limit-reads-2026-09-26"`

  - `"telemetry-destinations-2026-08-11"`

  - `"webhooks-2026-10-07"`

  - `"admin-user-sign-out-2026-10-08"`

  - `"message-threads-2026-08-12"`

  - `"analytics-usage-cost-2026-08-24"`

  - `"experimental-claude-tag-2026-10-21"`

  - `"admin-ip-allowlist-2026-10-22"`

  - `"ce-claude-code-managed-settings-2026-10-06"`

  - `"ce-connectors-2026-09-16"`

  - `"ce-project-tags-2026-10-09"`

  - `"efs-2026-10-01"`

  - `"google-managed-data-controls-2026-09-01"`

  - `"mcp-client-2026-11-21"`

  - `"platform-efs-attestation-2026-11-05"`

  - `"resumption-2026-10-08"`

  - `"thinking-display-titles-2026-12-01"`

  - `"user-profiles-billing-2026-10-01"`

## Returns

- `BetaClaudeTagBundleCredential object`

  A secret a Bundle holds for an outside service. Claude Tag adds it to the requests that a session sends to that service, and does not give it to the session.

  - `type: "bundle_credential"`

  - `id: string`

    The credential's identifier. Starts with `apc_`.

  - `allowed_hosts: array of string`

    The hosts the credential is sent to. An entry is a hostname, or `*.` followed by a domain, which covers the hosts under that domain and not the domain itself. Never empty.

  - `auth: BetaClaudeTagBundleCredentialAuth`

    How the credential authenticates.

    - `BetaClaudeTagBundleCredentialBearerAuth object`

      The credential sends fixed headers.

      - `type: "bearer"`

      - `headers: array of BetaClaudeTagBundleCredentialHeader`

        The headers it sends. Their values are never returned.

        - `name: string`

          The header's name.

    - `BetaClaudeTagBundleCredentialBasicAuth object`

      The credential sends a username and password by HTTP Basic authentication. Neither is returned.

      - `type: "basic"`

    - `BetaClaudeTagBundleCredentialAnthropicOIDCAuth object`

      A credential of the type `anthropic_oidc`, which is managed in claude.ai.

      - `type: "anthropic_oidc"`

    - `BetaClaudeTagBundleCredentialAWSSigV4Auth object`

      A credential of the type `aws_sigv4`, which is managed in claude.ai.

      - `type: "aws_sigv4"`

    - `BetaClaudeTagBundleCredentialBodyParamAuth object`

      A credential of the type `body_param`, which is managed in claude.ai.

      - `type: "body_param"`

    - `BetaClaudeTagBundleCredentialGCPServiceAccountKeyAuth object`

      An access token that Claude Tag gets with a Google Cloud service-account key.

      - `type: "gcp_service_account_key"`

      - `scope: string`

        The scope of its access tokens.

      - `subject: string or null`

        The email address of the Google Workspace user it acts as. Null when it acts as the service account.

    - `BetaClaudeTagBundleCredentialMCPOAuthAuth object`

      A credential of the type `mcp_oauth`, which is managed in claude.ai.

      - `type: "mcp_oauth"`

    - `BetaClaudeTagBundleCredentialOAuth2AuthorizationCodeAuth object`

      A credential of the type `oauth2_authorization_code`, which is managed in claude.ai.

      - `type: "oauth2_authorization_code"`

    - `BetaClaudeTagBundleCredentialOAuth2ClientCredentialsAuth object`

      A credential of the type `oauth2_client_credentials`, which is managed in claude.ai.

      - `type: "oauth2_client_credentials"`

    - `BetaClaudeTagBundleCredentialOAuth2JWTBearerAuth object`

      An access token that Claude Tag gets with a signed JWT (RFC 7523).

      - `type: "oauth2_jwt_bearer"`

      - `audience: string`

        The JWT's `aud` claim.

      - `issuer: string`

        The JWT's `iss` claim.

      - `jwt_lifetime_seconds: number`

        How many seconds each JWT is valid.

        format: int32

      - `scope: string or null`

        The JWT's `scope` claim. Null when it has none.

      - `subject: string or null`

        The JWT's `sub` claim. Null when it has none.

      - `token_endpoint: string`

        The URL that exchanges the JWT for an access token.

    - `BetaClaudeTagBundleCredentialGCPIAPAuth object`

      A credential of the type `gcp_iap`, which is managed in claude.ai.

      - `type: "gcp_iap"`

  - `bundle_id: string`

    The Bundle's identifier. Starts with `capp_`.

  - `created_at: string`

    Time the credential was created.

    format: date-time

  - `display_name: string`

    The credential's name. Always set.

  - `last_used_at: string or null`

    Time the credential was last sent. Null when it never was. It can trail the last use.

    format: date-time

  - `path_prefixes: array of string or null`

    The starts of the paths the credential is sent to. Empty when every path is allowed. Null when `read_only` is true.

  - `read_only: boolean`

    True when this API cannot update or delete the credential. A person changes it in claude.ai.

  - `updated_at: string`

    Time of the last change to the credential.

    format: date-time

## Errors

Any method can also return the general [HTTP errors](https://platform.claude.com/docs/en/api/errors?sdk=http).

Each code below is the value of `error.details.error_code` in the response body.

- `api_key_scope_missing` (HTTP status 403)

  The API key lacks the scope the request needs: `read:claude_tag` for a read, `write:claude_tag` for a change.

- `claude_tag_writes_not_enabled` (HTTP status 403)

  Changes through the Claude Tag API are not enabled for the organization.

- `compliance_configuration_restricted` (HTTP status 403)

  The organization's compliance configuration does not let Claude Tag store anything new.

- `organization_level_scoped_api_key_required` (HTTP status 403)

  The credential is not a scoped API key that is bound at the organization level.

## Example

```bash
curl https://api.anthropic.com/v1/organizations/claude_tag/bundles/$BUNDLE_ID/credentials/$CREDENTIAL_ID \
    -H 'anthropic-version: 2026-10-21' \
    -H 'anthropic-beta: experimental-claude-tag-2026-10-21' \
    -H "Authorization: Bearer $ANTHROPIC_API_KEY"
```

### Response (200)

```json
{
  "id": "apc_01SvpyRQK3nN6eH9uhRA7n1q",
  "allowed_hosts": [
    "api.example.com"
  ],
  "auth": {
    "headers": [
      {
        "name": "Authorization"
      }
    ],
    "type": "bearer"
  },
  "bundle_id": "capp_011CZkZjLP1cWxj5EtMmdgbq",
  "created_at": "2026-12-09T18:00:00Z",
  "display_name": "Internal billing API",
  "last_used_at": null,
  "path_prefixes": [
    "/api/v1/"
  ],
  "read_only": false,
  "type": "bundle_credential",
  "updated_at": "2026-12-09T18:00:00Z"
}
```