---
title: Get Bundle Domain
url: https://platform.claude.com/docs/en/api/beta/organization/claude_tag/bundles/domains/retrieve
---

# Get Bundle Domain

**GET** `/v1/organizations/claude_tag/bundles/{bundle_id}/domains/{domain_id}`

Get one Bundle Domain.

## Path parameters

- `bundle_id: string`

  The Bundle's identifier, starting with `capp_`.

- `domain_id: string`

  The Bundle Domain's identifier, starting with `apr_`.

## Headers

- `"anthropic-version": optional string`

  The version of the Claude API you want to use.

  Read more about versioning and our version history [here](https://platform.claude.com/docs/en/api/versioning?sdk=http).

- `"anthropic-beta": optional array of AnthropicBeta`

  This endpoint is in beta: requests must send `experimental-claude-tag-2026-10-21` in this header.

  - `string`

  - `"computer-use-2024-10-22"`

  - `"computer-use-2025-01-24"`

  - `"output-128k-2025-02-19"`

  - `"mcp-client-2025-04-04"`

  - `"mcp-client-2025-11-20"`

  - `"dev-full-thinking-2025-05-14"`

  - `"interleaved-thinking-2025-05-14"`

  - `"code-execution-2025-05-22"`

  - `"context-1m-2025-08-07"`

  - `"context-management-2025-06-27"`

  - `"model-context-window-exceeded-2025-08-26"`

  - `"fast-mode-2026-02-01"`

  - `"output-300k-2026-03-24"`

  - `"user-profiles-2026-03-24"`

  - `"user-profiles-2026-08-18"`

  - `"user-profiles-2026-09-04"`

  - `"advisor-tool-2026-03-01"`

  - `"managed-agents-2026-04-01"`

  - `"dreaming-2026-04-21"`

  - `"thinking-token-count-2026-05-13"`

  - `"server-side-fallback-2026-06-01"`

  - `"server-side-fallback-2026-07-01"`

  - `"fallback-credit-2026-06-01"`

  - `"fallback-credit-2026-07-01"`

  - `"agent-memory-2026-07-22"`

  - `"mid-conversation-tool-changes-2026-07-01"`

  - `"compact-2026-01-12"`

  - `"computer-use-2025-11-24"`

  - `"mcp-tunnels-2026-06-22"`

  - `"structured-outputs-2025-11-13"`

  - `"task-budgets-2026-03-13"`

  - `"thinking-display-updates-2026-08-18"`

  - `"mid-conversation-output-config-2026-07-01"`

  - `"thinking-binding-controls-2026-08-01"`

  - `"mid-conversation-system-clear-at-2026-08-21"`

  - `"compact-2026-09-04"`

  - `"inline-tools-2026-09-15"`

  - `"mcp-client-2026-09-15"`

  - `"ce-plugins-2026-09-01"`

  - `"spend-limit-reads-2026-09-26"`

  - `"telemetry-destinations-2026-08-11"`

  - `"webhooks-2026-10-07"`

  - `"admin-user-sign-out-2026-10-08"`

  - `"message-threads-2026-08-12"`

  - `"analytics-usage-cost-2026-08-24"`

  - `"experimental-claude-tag-2026-10-21"`

  - `"admin-ip-allowlist-2026-10-22"`

  - `"ce-claude-code-managed-settings-2026-10-06"`

  - `"ce-connectors-2026-09-16"`

  - `"ce-project-tags-2026-10-09"`

  - `"efs-2026-10-01"`

  - `"google-managed-data-controls-2026-09-01"`

  - `"mcp-client-2026-11-21"`

  - `"platform-efs-attestation-2026-11-05"`

  - `"resumption-2026-10-08"`

  - `"thinking-display-titles-2026-12-01"`

  - `"user-profiles-billing-2026-10-01"`

## Returns

- `BetaClaudeTagBundleDomain object`

  A network rule of a Bundle. It allows or blocks requests in the sessions that can use the Bundle.

  - `type: "bundle_domain"`

  - `id: string`

    The Bundle Domain's identifier. Starts with `apr_`.

  - `action: BetaClaudeTagBundleDomainAction`

    What happens to those requests.

    - `BetaClaudeTagBundleDomainAllow object`

      Let the requests through.

      - `type: "allow"`

    - `BetaClaudeTagBundleDomainBlock object`

      Refuse the requests.

      - `type: "block"`

  - `bundle_id: string`

    The Bundle's identifier. Starts with `capp_`.

  - `created_at: string`

    Time the Bundle Domain was created.

    format: date-time

  - `match: BetaClaudeTagBundleDomainMatch`

    The requests it covers.

    - `condition: string or null`

      A CEL expression that the requests also fit. Null when there is none. This API cannot set it.

    - `hosts: array of string`

      The hosts. An entry is a hostname, or `*.` followed by a domain, which covers the hosts under that domain and not the domain itself. `["*"]` covers every host. Never empty.

    - `methods: array of BetaClaudeTagBundleDomainMethod or null`

      The HTTP methods. Null for every method.

      - `"GET"`

      - `"HEAD"`

      - `"POST"`

      - `"PUT"`

      - `"PATCH"`

      - `"DELETE"`

      - `"OPTIONS"`

    - `path_patterns: array of string or null`

      RE2 regular expressions for the paths. Null for every path.

    - `ports: array of number or null`

      The ports. Null for every port.

  - `read_only: boolean`

    True when this API cannot update or delete the Bundle Domain.

  - `updated_at: string`

    Time of the last change to the Bundle Domain.

    format: date-time

## Errors

Any method can also return the general [HTTP errors](https://platform.claude.com/docs/en/api/errors?sdk=http).

Each code below is the value of `error.details.error_code` in the response body.

- `api_key_scope_missing` (HTTP status 403)

  The API key lacks the scope the request needs: `read:claude_tag` for a read, `write:claude_tag` for a change.

- `claude_tag_writes_not_enabled` (HTTP status 403)

  Changes through the Claude Tag API are not enabled for the organization.

- `compliance_configuration_restricted` (HTTP status 403)

  The organization's compliance configuration does not let Claude Tag store anything new.

- `organization_level_scoped_api_key_required` (HTTP status 403)

  The credential is not a scoped API key that is bound at the organization level.

## Example

```bash
curl https://api.anthropic.com/v1/organizations/claude_tag/bundles/$BUNDLE_ID/domains/$DOMAIN_ID \
    -H 'anthropic-version: 2026-10-21' \
    -H 'anthropic-beta: experimental-claude-tag-2026-10-21' \
    -H "Authorization: Bearer $ANTHROPIC_API_KEY"
```

### Response (200)

```json
{
  "id": "apr_01SvpyRQK3nN6eH9uhRA7n1q",
  "action": {
    "type": "allow"
  },
  "bundle_id": "capp_011CZkZjLP1cWxj5EtMmdgbq",
  "created_at": "2026-12-01T17:00:00Z",
  "match": {
    "condition": null,
    "hosts": [
      "example.com"
    ],
    "methods": [
      "GET",
      "HEAD",
      "OPTIONS"
    ],
    "path_patterns": [
      "^/docs(/|$)"
    ],
    "ports": [
      443
    ]
  },
  "read_only": false,
  "type": "bundle_domain",
  "updated_at": "2026-12-01T17:00:00Z"
}
```