---
title: Get Bundle Plugins
url: https://platform.claude.com/docs/en/api/beta/organization/claude_tag/bundles/plugins/retrieve
---

# Get Bundle Plugins

**GET** `/v1/organizations/claude_tag/bundles/{bundle_id}/plugins`

Get the identifiers of the Plugins a Bundle holds.

## Path parameters

- `bundle_id: string`

  The Bundle's identifier, starting with `capp_`.

## Headers

- `"anthropic-version": optional string`

  The version of the Claude API you want to use.

  Read more about versioning and our version history [here](https://platform.claude.com/docs/en/api/versioning?sdk=http).

- `"anthropic-beta": optional array of AnthropicBeta`

  This endpoint is in beta: requests must send `experimental-claude-tag-2026-10-21` in this header.

  - `string`

  - `"computer-use-2024-10-22"`

  - `"computer-use-2025-01-24"`

  - `"output-128k-2025-02-19"`

  - `"mcp-client-2025-04-04"`

  - `"mcp-client-2025-11-20"`

  - `"dev-full-thinking-2025-05-14"`

  - `"interleaved-thinking-2025-05-14"`

  - `"code-execution-2025-05-22"`

  - `"context-1m-2025-08-07"`

  - `"context-management-2025-06-27"`

  - `"model-context-window-exceeded-2025-08-26"`

  - `"fast-mode-2026-02-01"`

  - `"output-300k-2026-03-24"`

  - `"user-profiles-2026-03-24"`

  - `"user-profiles-2026-08-18"`

  - `"user-profiles-2026-09-04"`

  - `"advisor-tool-2026-03-01"`

  - `"managed-agents-2026-04-01"`

  - `"dreaming-2026-04-21"`

  - `"thinking-token-count-2026-05-13"`

  - `"server-side-fallback-2026-06-01"`

  - `"server-side-fallback-2026-07-01"`

  - `"fallback-credit-2026-06-01"`

  - `"fallback-credit-2026-07-01"`

  - `"agent-memory-2026-07-22"`

  - `"mid-conversation-tool-changes-2026-07-01"`

  - `"compact-2026-01-12"`

  - `"computer-use-2025-11-24"`

  - `"mcp-tunnels-2026-06-22"`

  - `"structured-outputs-2025-11-13"`

  - `"task-budgets-2026-03-13"`

  - `"thinking-display-updates-2026-08-18"`

  - `"mid-conversation-output-config-2026-07-01"`

  - `"thinking-binding-controls-2026-08-01"`

  - `"mid-conversation-system-clear-at-2026-08-21"`

  - `"compact-2026-09-04"`

  - `"inline-tools-2026-09-15"`

  - `"mcp-client-2026-09-15"`

  - `"ce-plugins-2026-09-01"`

  - `"spend-limit-reads-2026-09-26"`

  - `"telemetry-destinations-2026-08-11"`

  - `"webhooks-2026-10-07"`

  - `"admin-user-sign-out-2026-10-08"`

  - `"message-threads-2026-08-12"`

  - `"analytics-usage-cost-2026-08-24"`

  - `"experimental-claude-tag-2026-10-21"`

  - `"admin-ip-allowlist-2026-10-22"`

  - `"ce-claude-code-managed-settings-2026-10-06"`

  - `"ce-connectors-2026-09-16"`

  - `"ce-project-tags-2026-10-09"`

  - `"efs-2026-10-01"`

  - `"google-managed-data-controls-2026-09-01"`

  - `"mcp-client-2026-11-21"`

  - `"platform-efs-attestation-2026-11-05"`

  - `"resumption-2026-10-08"`

  - `"thinking-display-titles-2026-12-01"`

  - `"user-profiles-billing-2026-10-01"`

## Returns

- `BetaClaudeTagBundlePlugins object`

  The Plugins a Bundle holds, which load in the sessions that can use the Bundle.

  - `type: "bundle_plugins"`

  - `bundle_id: string`

    The Bundle's identifier. Starts with `capp_`.

  - `plugin_ids: array of string`

    The Plugins' identifiers, in the order the Bundle holds them. Each starts with `plugin_`, except that an entry added in claude.ai can have another form. Empty when it holds none.

## Errors

Any method can also return the general [HTTP errors](https://platform.claude.com/docs/en/api/errors?sdk=http).

Each code below is the value of `error.details.error_code` in the response body.

- `api_key_scope_missing` (HTTP status 403)

  The API key lacks the scope the request needs: `read:claude_tag` for a read, `write:claude_tag` for a change.

- `claude_tag_writes_not_enabled` (HTTP status 403)

  Changes through the Claude Tag API are not enabled for the organization.

- `compliance_configuration_restricted` (HTTP status 403)

  The organization's compliance configuration does not let Claude Tag store anything new.

- `organization_level_scoped_api_key_required` (HTTP status 403)

  The credential is not a scoped API key that is bound at the organization level.

## Example

```bash
curl https://api.anthropic.com/v1/organizations/claude_tag/bundles/$BUNDLE_ID/plugins \
    -H 'anthropic-version: 2026-10-21' \
    -H 'anthropic-beta: experimental-claude-tag-2026-10-21' \
    -H "Authorization: Bearer $ANTHROPIC_API_KEY"
```

### Response (200)

```json
{
  "bundle_id": "capp_011CZkZjLP1cWxj5EtMmdgbq",
  "plugin_ids": [
    "plugin_01JyHfbRkZvD1gW7oTqXc3Ne"
  ],
  "type": "bundle_plugins"
}
```