---
title: Get Bundle Repositories
url: https://platform.claude.com/docs/en/api/beta/organization/claude_tag/bundles/repositories/retrieve
---

# Get Bundle Repositories

**GET** `/v1/organizations/claude_tag/bundles/{bundle_id}/repositories`

Get the GitHub repositories a Bundle grants Claude write access or read-only access to, by their current names. Access to a personal account's repositories and access that Claude's GitHub App cannot use now are not returned.

## Path parameters

- `bundle_id: string`

  The Bundle's identifier, starting with `capp_`.

## Headers

- `"anthropic-version": optional string`

  The version of the Claude API you want to use.

  Read more about versioning and our version history [here](https://platform.claude.com/docs/en/api/versioning?sdk=http).

- `"anthropic-beta": optional array of AnthropicBeta`

  This endpoint is in beta: requests must send `experimental-claude-tag-2026-10-21` in this header.

  - `string`

  - `"computer-use-2024-10-22"`

  - `"computer-use-2025-01-24"`

  - `"output-128k-2025-02-19"`

  - `"mcp-client-2025-04-04"`

  - `"mcp-client-2025-11-20"`

  - `"dev-full-thinking-2025-05-14"`

  - `"interleaved-thinking-2025-05-14"`

  - `"code-execution-2025-05-22"`

  - `"context-1m-2025-08-07"`

  - `"context-management-2025-06-27"`

  - `"model-context-window-exceeded-2025-08-26"`

  - `"fast-mode-2026-02-01"`

  - `"output-300k-2026-03-24"`

  - `"user-profiles-2026-03-24"`

  - `"user-profiles-2026-08-18"`

  - `"user-profiles-2026-09-04"`

  - `"advisor-tool-2026-03-01"`

  - `"managed-agents-2026-04-01"`

  - `"dreaming-2026-04-21"`

  - `"thinking-token-count-2026-05-13"`

  - `"server-side-fallback-2026-06-01"`

  - `"server-side-fallback-2026-07-01"`

  - `"fallback-credit-2026-06-01"`

  - `"fallback-credit-2026-07-01"`

  - `"agent-memory-2026-07-22"`

  - `"mid-conversation-tool-changes-2026-07-01"`

  - `"compact-2026-01-12"`

  - `"computer-use-2025-11-24"`

  - `"mcp-tunnels-2026-06-22"`

  - `"structured-outputs-2025-11-13"`

  - `"task-budgets-2026-03-13"`

  - `"thinking-display-updates-2026-08-18"`

  - `"mid-conversation-output-config-2026-07-01"`

  - `"thinking-binding-controls-2026-08-01"`

  - `"mid-conversation-system-clear-at-2026-08-21"`

  - `"compact-2026-09-04"`

  - `"inline-tools-2026-09-15"`

  - `"mcp-client-2026-09-15"`

  - `"ce-plugins-2026-09-01"`

  - `"spend-limit-reads-2026-09-26"`

  - `"telemetry-destinations-2026-08-11"`

  - `"webhooks-2026-10-07"`

  - `"admin-user-sign-out-2026-10-08"`

  - `"message-threads-2026-08-12"`

  - `"analytics-usage-cost-2026-08-24"`

  - `"experimental-claude-tag-2026-10-21"`

  - `"admin-ip-allowlist-2026-10-22"`

  - `"ce-claude-code-managed-settings-2026-10-06"`

  - `"ce-connectors-2026-09-16"`

  - `"ce-project-tags-2026-10-09"`

  - `"efs-2026-10-01"`

  - `"google-managed-data-controls-2026-09-01"`

  - `"mcp-client-2026-11-21"`

  - `"platform-efs-attestation-2026-11-05"`

  - `"resumption-2026-10-08"`

  - `"thinking-display-titles-2026-12-01"`

  - `"user-profiles-billing-2026-10-01"`

## Returns

- `BetaClaudeTagBundleRepositories object`

  The GitHub repositories a Bundle grants Claude write access or read-only access to.

  - `type: "bundle_repositories"`

  - `bundle_id: string`

    The Bundle's identifier, starting with `capp_`.

  - `read_only_repositories: array of string`

    The repositories with read-only access, spelled and sorted like `repositories`. A repository with write access is only in `repositories`.

  - `repositories: array of string`

    The repositories with write access. Entries of the form `owner/repo`, or `owner/*` for every repository Claude's GitHub App reaches in that GitHub organization, with `host/` in front on a GitHub Enterprise host. Each is spelled as GitHub spells it now, and the list is sorted by code point after lowercasing.

## Errors

Any method can also return the general [HTTP errors](https://platform.claude.com/docs/en/api/errors?sdk=http).

Each code below is the value of `error.details.error_code` in the response body.

- `api_key_scope_missing` (HTTP status 403)

  The API key lacks the scope the request needs: `read:claude_tag` for a read, `write:claude_tag` for a change.

- `claude_tag_writes_not_enabled` (HTTP status 403)

  Changes through the Claude Tag API are not enabled for the organization.

- `compliance_configuration_restricted` (HTTP status 403)

  The organization's compliance configuration does not let Claude Tag store anything new.

- `organization_level_scoped_api_key_required` (HTTP status 403)

  The credential is not a scoped API key that is bound at the organization level.

## Example

```bash
curl https://api.anthropic.com/v1/organizations/claude_tag/bundles/$BUNDLE_ID/repositories \
    -H 'anthropic-version: 2026-10-21' \
    -H 'anthropic-beta: experimental-claude-tag-2026-10-21' \
    -H "Authorization: Bearer $ANTHROPIC_API_KEY"
```

### Response (200)

```json
{
  "bundle_id": "capp_011CZkZjLP1cWxj5EtMmdgbq",
  "read_only_repositories": [
    "acme/docs"
  ],
  "repositories": [
    "acme/api",
    "acme-labs/*"
  ],
  "type": "bundle_repositories"
}
```