---
title: Get Bundle Target
url: https://platform.claude.com/docs/en/api/beta/organization/claude_tag/bundles/targets/retrieve
---

# Get Bundle Target

**GET** `/v1/organizations/claude_tag/bundles/{bundle_id}/targets/{target_id}`

Get one Bundle Target. Returns 404 when `target_id` is the identifier of another Bundle's Bundle Target, or the Bundle Target was detached.

## Path parameters

- `bundle_id: string`

  The Bundle's identifier, starting with `capp_`.

- `target_id: string`

  The Bundle Target's identifier, starting with `btgt_`. Attach Bundle and List Bundle Targets return it. It is never the identifier of the channel or workspace.

## Headers

- `"anthropic-version": optional string`

  The version of the Claude API you want to use.

  Read more about versioning and our version history [here](https://platform.claude.com/docs/en/api/versioning?sdk=http).

- `"anthropic-beta": optional array of AnthropicBeta`

  This endpoint is in beta: requests must send `experimental-claude-tag-2026-10-21` in this header.

  - `string`

  - `"computer-use-2024-10-22"`

  - `"computer-use-2025-01-24"`

  - `"output-128k-2025-02-19"`

  - `"mcp-client-2025-04-04"`

  - `"mcp-client-2025-11-20"`

  - `"dev-full-thinking-2025-05-14"`

  - `"interleaved-thinking-2025-05-14"`

  - `"code-execution-2025-05-22"`

  - `"context-1m-2025-08-07"`

  - `"context-management-2025-06-27"`

  - `"model-context-window-exceeded-2025-08-26"`

  - `"fast-mode-2026-02-01"`

  - `"output-300k-2026-03-24"`

  - `"user-profiles-2026-03-24"`

  - `"user-profiles-2026-08-18"`

  - `"user-profiles-2026-09-04"`

  - `"advisor-tool-2026-03-01"`

  - `"managed-agents-2026-04-01"`

  - `"dreaming-2026-04-21"`

  - `"thinking-token-count-2026-05-13"`

  - `"server-side-fallback-2026-06-01"`

  - `"server-side-fallback-2026-07-01"`

  - `"fallback-credit-2026-06-01"`

  - `"fallback-credit-2026-07-01"`

  - `"agent-memory-2026-07-22"`

  - `"mid-conversation-tool-changes-2026-07-01"`

  - `"compact-2026-01-12"`

  - `"computer-use-2025-11-24"`

  - `"mcp-tunnels-2026-06-22"`

  - `"structured-outputs-2025-11-13"`

  - `"task-budgets-2026-03-13"`

  - `"thinking-display-updates-2026-08-18"`

  - `"mid-conversation-output-config-2026-07-01"`

  - `"thinking-binding-controls-2026-08-01"`

  - `"mid-conversation-system-clear-at-2026-08-21"`

  - `"compact-2026-09-04"`

  - `"inline-tools-2026-09-15"`

  - `"mcp-client-2026-09-15"`

  - `"ce-plugins-2026-09-01"`

  - `"spend-limit-reads-2026-09-26"`

  - `"telemetry-destinations-2026-08-11"`

  - `"webhooks-2026-10-07"`

  - `"admin-user-sign-out-2026-10-08"`

  - `"message-threads-2026-08-12"`

  - `"analytics-usage-cost-2026-08-24"`

  - `"experimental-claude-tag-2026-10-21"`

  - `"admin-ip-allowlist-2026-10-22"`

  - `"ce-claude-code-managed-settings-2026-10-06"`

  - `"ce-connectors-2026-09-16"`

  - `"ce-project-tags-2026-10-09"`

  - `"efs-2026-10-01"`

  - `"google-managed-data-controls-2026-09-01"`

  - `"mcp-client-2026-11-21"`

  - `"platform-efs-attestation-2026-11-05"`

  - `"resumption-2026-10-08"`

  - `"thinking-display-titles-2026-12-01"`

  - `"user-profiles-billing-2026-10-01"`

## Returns

- `BetaClaudeTagBundleTarget = BetaClaudeTagSlackChannelBundleTarget or BetaClaudeTagSlackWorkspaceBundleTarget`

  One Bundle attached to one Slack channel or one Slack workspace. More types of target can be added.

  - `BetaClaudeTagSlackChannelBundleTarget object`

    One Bundle attached to one Slack channel. The Bundle can be used in that channel only.

    - `type: "slack_channel"`

    - `id: string`

      The Bundle Target's identifier. Starts with `btgt_`. No two Bundle Targets have the same one, and the same Bundle and target always give the same one, also after a detach and a new attach. It is opaque.

    - `created_at: string`

      Time the Bundle was attached.

      format: date-time

    - `slack_channel_id: string`

      The identifier of the Slack channel the Bundle is attached to, starting with `slch_`. It is the channel object's `id`, not Slack's `channel_id`.

  - `BetaClaudeTagSlackWorkspaceBundleTarget object`

    One Bundle attached to one Slack workspace. The Bundle can be used in the workspace and in every channel in it.

    - `type: "slack_workspace"`

    - `id: string`

      The Bundle Target's identifier. Starts with `btgt_`. No two Bundle Targets have the same one, and the same Bundle and target always give the same one, also after a detach and a new attach. It is opaque.

    - `created_at: string`

      Time the Bundle was attached.

      format: date-time

    - `slack_workspace_id: string`

      The identifier of the Slack workspace the Bundle is attached to, starting with `slws_`.

## Errors

Any method can also return the general [HTTP errors](https://platform.claude.com/docs/en/api/errors?sdk=http).

Each code below is the value of `error.details.error_code` in the response body.

- `api_key_scope_missing` (HTTP status 403)

  The API key lacks the scope the request needs: `read:claude_tag` for a read, `write:claude_tag` for a change.

- `claude_tag_writes_not_enabled` (HTTP status 403)

  Changes through the Claude Tag API are not enabled for the organization.

- `compliance_configuration_restricted` (HTTP status 403)

  The organization's compliance configuration does not let Claude Tag store anything new.

- `organization_level_scoped_api_key_required` (HTTP status 403)

  The credential is not a scoped API key that is bound at the organization level.

## Example

```bash
curl https://api.anthropic.com/v1/organizations/claude_tag/bundles/$BUNDLE_ID/targets/$TARGET_ID \
    -H 'anthropic-version: 2026-10-21' \
    -H 'anthropic-beta: experimental-claude-tag-2026-10-21' \
    -H "Authorization: Bearer $ANTHROPIC_API_KEY"
```

### Response (200)

```json
{
  "id": "id",
  "created_at": "2019-12-27T18:11:19.117Z",
  "slack_channel_id": "slack_channel_id",
  "type": "slack_channel"
}
```