---
title: Get Chat Project Usage
url: https://platform.claude.com/docs/en/api/beta/organization/analytics/apps/chat/projects/list
---

# Get Chat Project Usage

**GET** `/v1/organizations/analytics/apps/chat/projects`

Get per-project activity for a given day, with cursor-based pagination.

Returns activity metrics for each project in the organization, sorted by
project ID. Use `group_by[]` to break projects out per member or per RBAC
group, and `filter[]` to scope results; the parameter descriptions list the
supported dimensions. Available to organizations on a Claude Enterprise
plan. Requires an API key with the `read:analytics` scope.

## Query parameters

- `date: optional string`

  UTC date in YYYY-MM-DD format. The day to get project activity for. Data is typically available with a 1-day lag (varies by query; the error for a too-recent date names the latest available day) and may be revised by a few percent over the following days. No earlier than 2026-01-01.

  format: date

- `ending_date: optional string`

  UTC date in YYYY-MM-DD format. End of the date range (exclusive); only valid with `starting_date`. Data is typically available with a 1-day lag (varies by query; the error for a too-recent date names the latest available day), so this can be at most today — which is also the default when omitted, resolved once when the first page is served and reused for the rest of the pagination sequence. At most 366 days after `starting_date`.

  format: date

- `"filter[]": optional array of string`

  Filters as `dimension:value`, e.g. `filter[]=rbac_group_id:{id}`. Repeat the param for OR within a dimension and across dimensions for AND. Supported dimensions on this endpoint: `project_id`, `rbac_group_id`, `user_id`. Value forms: `project_id` takes a tagged project id (`claude_proj_...`); `rbac_group_id` takes the tagged id (`rbac_group_...`, as emitted in responses and by the spend-limits API) or a bare group UUID, and matches users who held the group at any point during each covered UTC day (time-of-usage attribution); `user_id` takes a tagged user id (`user_...`), as emitted in responses. An unsupported dimension returns 400. At most 100 entries.

  maxItems: 100

- `"group_by[]": optional array of BetaAnalyticsProjectGroupBy`

  Dimensions to break results out by (e.g. `group_by[]=user_id`). Supported on this endpoint: `rbac_group_id`, `user_id`. Grouped rows carry the requested dimension values as additional fields and paginate like ungrouped responses via `next_page`; an unsupported dimension returns 400. `rbac_group_id` attributes a user to every group they held at any point during each covered UTC day, so grouped rows are not an exclusive partition and can sum above org-level totals. At most 100 entries.

  maxItems: 100

  - `"rbac_group_id"`

  - `"user_id"`

- `limit: optional number`

  Number of results per page (1-1000, default 100).

  minimum: 1, maximum: 1000

- `order: optional BetaAnalyticsOrder`

  Sort direction: `asc` or `desc`. Defaults to `asc` for the endpoint's sort column and to `desc` when `order_by` names a metric (a top-N ranking). Applies to `order_by`, or to the endpoint's default sort field when `order_by` is omitted.

  - `"asc"`

  - `"desc"`

- `order_by: optional string`

  Sort field. Supported on this endpoint: `project_id`. An unsupported value returns 400. The default is `project_id`. Sending it, or `order` without `order_by`, returns 400 if the request also has `group_by[]` or a filter on `rbac_group_id` or `user_id`.

- `page: optional string`

  Opaque cursor from a previous response's `next_page` field.

- `starting_date: optional string`

  UTC date in YYYY-MM-DD format. Start of a date range (inclusive). Enables rollup mode: one row per entity aggregated over the whole range — addable counters are summed across days, and a distinct count is never summed where summing could double-count (a field's range value is recomputed exactly over the window, approximate with typical error under 2%, null, or — for the creation-event counts, whose per-day values cannot overlap — a per-day sum that is itself exact; each field's own description says which). Use either `date` or `starting_date`, not both. Data is typically available with a 1-day lag (varies by query; the error for a too-recent date names the latest available day) and may be revised by a few percent over the following days. No earlier than 2026-01-01.

  format: date

## Headers

- `"anthropic-version": optional string`

  The version of the Claude API you want to use.

  Read more about versioning and our version history [here](https://platform.claude.com/docs/en/api/versioning?sdk=http).

## Returns

- `data: array of BetaAnalyticsProjectActivity`

  - `created_at: string or null`

    Project creation timestamp in RFC 3339 format. Null if the project was deleted before attribution was recorded.

    format: date-time

  - `created_by: BetaAnalyticsUser or null`

    User who created the project. Null if the project was deleted before attribution was recorded, or if the creator's account no longer exists.

    - `type: "user"`

      Object type. Always `user`.

      default: user

    - `id: string`

      Tagged user identifier (e.g. `user_...`)

    - `email_address: string`

      Email address of the user

  - `distinct_conversation_count: number or null`

    Number of distinct conversations in the project. Null on aggregated rows where a distinct count cannot be computed.

  - `distinct_user_count: number`

    Number of distinct users who used the project on the requested day, or, in date-range mode, over the requested window — recomputed as an exact distinct count over the window, never a sum of per-day values.

  - `message_count: number`

    Number of messages sent in the project on the requested day

  - `project_id: string`

    Tagged project identifier (e.g. `claude_proj_...`)

  - `project_name: string`

    Name of the project

  - `rbac_group_id: optional string or null`

    Tagged RBAC group identifier (`rbac_group_...`), matching the spend-limits API spelling. Present only when the request grouped by `rbac_group_id`.

  - `rbac_group_name: optional string or null`

    Resolved RBAC group display name, alongside `rbac_group_id` when name resolution is available. Null if the group has been deleted or its name could not be resolved; `rbac_group_id` remains the stable key.

  - `user_id: optional string or null`

    Tagged user identifier (e.g. `user_...`). Present only when the request grouped by `user_id`.

- `next_page: string or null`

  Opaque cursor for the next page, or null if no more results

## Example

```bash
curl https://api.anthropic.com/v1/organizations/analytics/apps/chat/projects \
    -H 'anthropic-version: 2026-10-21' \
    -H "Authorization: Bearer $ANTHROPIC_API_KEY"
```

### Response (200)

```json
{
  "data": [
    {
      "created_at": "2019-12-27T18:11:19.117Z",
      "created_by": {
        "id": "id",
        "email_address": "email_address",
        "type": "user"
      },
      "distinct_conversation_count": 0,
      "distinct_user_count": 0,
      "message_count": 0,
      "project_id": "project_id",
      "project_name": "project_name",
      "rbac_group_id": "rbac_group_id",
      "rbac_group_name": "rbac_group_name",
      "user_id": "user_id"
    }
  ],
  "next_page": "next_page"
}
```