---
title: Get Claude Code Managed Settings Configuration
url: https://platform.claude.com/docs/en/api/beta/organization/claude_code/managed_settings/configuration/retrieve
---

# Get Claude Code Managed Settings Configuration

**GET** `/v1/organizations/claude_code/managed_settings/configuration`

Retrieve the organization's Claude Code managed settings mode and RBAC Group order.

**Accepted credentials:** an organization-level Admin API key with the `read:claude_code_managed_settings` scope.

Every request must include the beta header `anthropic-beta: ce-claude-code-managed-settings-2026-10-06`. A request without it, or from an organization not enabled for this beta, returns `404`. The Claude Code Managed Settings API is in beta and is available to Claude Enterprise organizations only.

## Headers

- `"anthropic-version": optional string`

  The version of the Claude API you want to use.

  Read more about versioning and our version history [here](https://platform.claude.com/docs/en/api/versioning?sdk=http).

- `"anthropic-beta": array of AnthropicBeta`

  This endpoint is in beta: requests must send `ce-claude-code-managed-settings-2026-10-06` in this header.

  - `string`

  - `"computer-use-2024-10-22"`

  - `"computer-use-2025-01-24"`

  - `"output-128k-2025-02-19"`

  - `"mcp-client-2025-04-04"`

  - `"mcp-client-2025-11-20"`

  - `"dev-full-thinking-2025-05-14"`

  - `"interleaved-thinking-2025-05-14"`

  - `"code-execution-2025-05-22"`

  - `"context-1m-2025-08-07"`

  - `"context-management-2025-06-27"`

  - `"model-context-window-exceeded-2025-08-26"`

  - `"fast-mode-2026-02-01"`

  - `"output-300k-2026-03-24"`

  - `"user-profiles-2026-03-24"`

  - `"user-profiles-2026-08-18"`

  - `"user-profiles-2026-09-04"`

  - `"advisor-tool-2026-03-01"`

  - `"managed-agents-2026-04-01"`

  - `"dreaming-2026-04-21"`

  - `"thinking-token-count-2026-05-13"`

  - `"server-side-fallback-2026-06-01"`

  - `"server-side-fallback-2026-07-01"`

  - `"fallback-credit-2026-06-01"`

  - `"fallback-credit-2026-07-01"`

  - `"agent-memory-2026-07-22"`

  - `"mid-conversation-tool-changes-2026-07-01"`

  - `"compact-2026-01-12"`

  - `"computer-use-2025-11-24"`

  - `"mcp-tunnels-2026-06-22"`

  - `"structured-outputs-2025-11-13"`

  - `"task-budgets-2026-03-13"`

  - `"thinking-display-updates-2026-08-18"`

  - `"mid-conversation-output-config-2026-07-01"`

  - `"thinking-binding-controls-2026-08-01"`

  - `"mid-conversation-system-clear-at-2026-08-21"`

  - `"compact-2026-09-04"`

  - `"inline-tools-2026-09-15"`

  - `"mcp-client-2026-09-15"`

  - `"ce-plugins-2026-09-01"`

  - `"spend-limit-reads-2026-09-26"`

  - `"telemetry-destinations-2026-08-11"`

  - `"webhooks-2026-10-07"`

  - `"admin-user-sign-out-2026-10-08"`

  - `"message-threads-2026-08-12"`

  - `"analytics-usage-cost-2026-08-24"`

  - `"experimental-claude-tag-2026-10-21"`

  - `"admin-ip-allowlist-2026-10-22"`

  - `"ce-claude-code-managed-settings-2026-10-06"`

  - `"ce-connectors-2026-09-16"`

  - `"ce-project-tags-2026-10-09"`

  - `"efs-2026-10-01"`

  - `"google-managed-data-controls-2026-09-01"`

  - `"mcp-client-2026-11-21"`

  - `"platform-efs-attestation-2026-11-05"`

  - `"resumption-2026-10-08"`

  - `"thinking-display-titles-2026-12-01"`

  - `"user-profiles-billing-2026-10-01"`

## Returns

- `BetaClaudeCodeManagedSettingsConfiguration object`

  - `type: "claude_code_managed_settings_configuration"`

    Always `claude_code_managed_settings_configuration`.

    default: claude_code_managed_settings_configuration

  - `mode: BetaClaudeCodeManagedSettingsMode`

    How the organization serves managed settings. In `organization` mode every member receives the organization settings, which are set in claude.ai. In `rbac_groups` mode each member receives the settings of the first RBAC Group in `rbac_group_order` that they belong to. A member in none of them receives the default settings, or no settings if no default is set.

    - `BetaClaudeCodeManagedSettingsOrganizationMode object`

      - `type: "organization"`

        Always `organization`.

        default: organization

    - `BetaClaudeCodeManagedSettingsRBACGroupsMode object`

      - `type: "rbac_groups"`

        Always `rbac_groups`.

        default: rbac_groups

  - `mode_updated_at: string or null`

    When the mode last changed, in RFC 3339 format, or `null` if it never has.

    format: date-time

  - `rbac_group_order: array of string`

    The ID of every RBAC Group with settings, deleted groups included, highest precedence first.

  - `rbac_group_order_version: string`

    An opaque version of `rbac_group_order`, which changes whenever the order does. Send it back with a new order.

## Example

```bash
curl https://api.anthropic.com/v1/organizations/claude_code/managed_settings/configuration \
    -H 'anthropic-version: 2026-10-21' \
    -H 'anthropic-beta: ce-claude-code-managed-settings-2026-10-06' \
    -H "Authorization: Bearer $ANTHROPIC_API_KEY"
```

### Response (200)

```json
{
  "mode": {
    "type": "organization"
  },
  "mode_updated_at": "2019-12-27T18:11:19.117Z",
  "rbac_group_order": [
    "rbac_group_012rppKaSVsmTo6NqRDXQXNF"
  ],
  "rbac_group_order_version": "rbac_group_order_version",
  "type": "claude_code_managed_settings_configuration"
}
```