---
title: Get Claude Code Usage Report
url: https://platform.claude.com/docs/en/api/beta/organization/usage_report/retrieve_claude_code
---

# Get Claude Code Usage Report

**GET** `/v1/organizations/usage_report/claude_code`

Retrieve daily aggregated usage metrics for Claude Code users.
Enables organizations to analyze developer productivity and build custom dashboards.

## Query parameters

- `starting_at: string`

  UTC date in YYYY-MM-DD format. Returns metrics for this single day only.

  format: date, pattern: ^\d{4}-\d{2}-\d{2}$

- `limit: optional number`

  Number of records per page (default: 20, max: 1000).

  default: 20, minimum: 1, maximum: 1000

- `page: optional string`

  Opaque cursor token from previous response's `next_page` field.

## Headers

- `"anthropic-version": optional string`

  The version of the Claude API you want to use.

  Read more about versioning and our version history [here](https://platform.claude.com/docs/en/api/versioning?sdk=http).

## Returns

- `BetaClaudeCodeUsageReport object`

  - `data: array of object`

    List of Claude Code usage records for the requested date.

    - `actor: UserActor or APIActor`

      The user or API key that performed the Claude Code actions.

      - `UserActor object`

        - `type: "user_actor"`

          Actor type. Always `"user_actor"` for a user.

        - `email_address: string`

          Email address of the user who performed Claude Code actions.

      - `APIActor object`

        - `type: "api_actor"`

          Actor type. Always `"api_actor"` for an API key.

        - `api_key_name: string`

          Name of the API key used to perform Claude Code actions.

    - `core_metrics: object`

      Core productivity metrics measuring Claude Code usage and impact.

      - `commits_by_claude_code: number`

        Number of git commits created through Claude Code's commit functionality.

      - `lines_of_code: object`

        Statistics on code changes made through Claude Code.

        - `added: number`

          Total number of lines of code added across all files by Claude Code.

        - `removed: number`

          Total number of lines of code removed across all files by Claude Code.

      - `num_sessions: number`

        Number of distinct Claude Code sessions initiated by this actor.

      - `pull_requests_by_claude_code: number`

        Number of pull requests created through Claude Code's PR functionality.

    - `customer_type: "api" or "subscription"`

      Type of customer account (api for API customers, subscription for Pro/Team customers).

      - `"api"`

      - `"subscription"`

    - `date: string`

      UTC day the usage metrics cover, as an RFC 3339 timestamp at midnight UTC
      (for example `2025-08-08T00:00:00Z`).

      format: date-time

    - `is_remote: boolean`

      Whether the usage came from remote Claude Code sessions, such as Claude Code
      on the web. Remote and local usage are reported as separate rows.

    - `model_breakdown: array of object`

      Token usage and cost breakdown by AI model used.

      - `estimated_cost: object`

        Estimated cost for using this model

        - `amount: number`

          Estimated cost amount in minor currency units (e.g., cents for USD).

        - `currency: string`

          Currency code for the estimated cost (e.g., 'USD').

      - `model: string`

        Name of the AI model used for Claude Code interactions.

      - `tokens: object`

        Token usage breakdown for this model

        - `cache_creation: number`

          Number of cache creation tokens consumed by this model.

        - `cache_read: number`

          Number of cache read tokens consumed by this model.

        - `input: number`

          Number of input tokens consumed by this model.

        - `output: number`

          Number of output tokens generated by this model.

    - `organization_id: string`

      ID of the organization that owns the Claude Code usage.

    - `terminal_type: string`

      Type of terminal or environment where Claude Code was used.

    - `tool_actions: map[object]`

      Breakdown of tool action acceptance and rejection rates by tool type.

      - `accepted: number`

        Number of tool action proposals that the user accepted.

      - `rejected: number`

        Number of tool action proposals that the user rejected.

    - `subscription_type: optional "enterprise" or "team" or null`

      Subscription tier for subscription customers. `null` for API customers.

      - `"enterprise"`

      - `"team"`

  - `has_more: boolean`

    True if there are more records available beyond the current page.

  - `next_page: string or null`

    Opaque cursor token for fetching the next page of results, or null if no more pages are available.

## Example

```bash
curl -G https://api.anthropic.com/v1/organizations/usage_report/claude_code \
    -H 'anthropic-version: 2026-10-21' \
    -H "Authorization: Bearer $ANTHROPIC_API_KEY" \
    -d 'starting_at=2026-07-01'
```

### Response (200)

```json
{
  "data": [
    {
      "actor": {
        "email_address": "user@example.com",
        "type": "user_actor"
      },
      "core_metrics": {
        "commits_by_claude_code": 8,
        "lines_of_code": {
          "added": 342,
          "removed": 128
        },
        "num_sessions": 15,
        "pull_requests_by_claude_code": 2
      },
      "customer_type": "api",
      "date": "2025-08-08T00:00:00Z",
      "is_remote": false,
      "model_breakdown": [
        {
          "estimated_cost": {
            "amount": 186,
            "currency": "USD"
          },
          "model": "claude-opus-5-5",
          "tokens": {
            "cache_creation": 2340,
            "cache_read": 8790,
            "input": 45230,
            "output": 12450
          }
        },
        {
          "estimated_cost": {
            "amount": 42,
            "currency": "USD"
          },
          "model": "claude-sonnet-5-5",
          "tokens": {
            "cache_creation": 890,
            "cache_read": 3420,
            "input": 23100,
            "output": 5680
          }
        }
      ],
      "organization_id": "12345678-1234-5678-1234-567812345678",
      "terminal_type": "iTerm.app",
      "tool_actions": {
        "edit_tool": {
          "accepted": 25,
          "rejected": 3
        },
        "multi_edit_tool": {
          "accepted": 12,
          "rejected": 1
        },
        "notebook_edit_tool": {
          "accepted": 5,
          "rejected": 2
        },
        "write_tool": {
          "accepted": 8,
          "rejected": 0
        }
      },
      "subscription_type": "enterprise"
    }
  ],
  "has_more": true,
  "next_page": "page_MjAyNS0wNS0xNFQwMDowMDowMFo="
}
```