---
title: Get Compliance Settings
url: https://platform.claude.com/docs/en/api/beta/organization/compliance_settings/retrieve
---

# Get Compliance Settings

**GET** `/v1/organizations/compliance_settings`

Retrieve your organization's Compliance Settings.

Compliance Settings is a singleton resource: there is exactly one per
organization, addressed without an identifier. The `state` field reflects
whether the Compliance API is enabled. An organization with a parent
organization reads the state inherited from the parent's configuration, or
`enabled` if the Compliance API is on for that organization by itself.

## Headers

- `"anthropic-version": optional string`

  The version of the Claude API you want to use.

  Read more about versioning and our version history [here](https://platform.claude.com/docs/en/api/versioning?sdk=http).

- `"anthropic-beta": optional array of AnthropicBeta`

  Optional. Send `efs-2026-10-01` in this header to use this endpoint's beta features: additional parameters, accepted values and response fields.

  - `string`

  - `"computer-use-2024-10-22"`

  - `"computer-use-2025-01-24"`

  - `"output-128k-2025-02-19"`

  - `"mcp-client-2025-04-04"`

  - `"mcp-client-2025-11-20"`

  - `"dev-full-thinking-2025-05-14"`

  - `"interleaved-thinking-2025-05-14"`

  - `"code-execution-2025-05-22"`

  - `"context-1m-2025-08-07"`

  - `"context-management-2025-06-27"`

  - `"model-context-window-exceeded-2025-08-26"`

  - `"fast-mode-2026-02-01"`

  - `"output-300k-2026-03-24"`

  - `"user-profiles-2026-03-24"`

  - `"user-profiles-2026-08-18"`

  - `"user-profiles-2026-09-04"`

  - `"advisor-tool-2026-03-01"`

  - `"managed-agents-2026-04-01"`

  - `"dreaming-2026-04-21"`

  - `"thinking-token-count-2026-05-13"`

  - `"server-side-fallback-2026-06-01"`

  - `"server-side-fallback-2026-07-01"`

  - `"fallback-credit-2026-06-01"`

  - `"fallback-credit-2026-07-01"`

  - `"agent-memory-2026-07-22"`

  - `"mid-conversation-tool-changes-2026-07-01"`

  - `"compact-2026-01-12"`

  - `"computer-use-2025-11-24"`

  - `"mcp-tunnels-2026-06-22"`

  - `"structured-outputs-2025-11-13"`

  - `"task-budgets-2026-03-13"`

  - `"thinking-display-updates-2026-08-18"`

  - `"mid-conversation-output-config-2026-07-01"`

  - `"thinking-binding-controls-2026-08-01"`

  - `"mid-conversation-system-clear-at-2026-08-21"`

  - `"compact-2026-09-04"`

  - `"inline-tools-2026-09-15"`

  - `"mcp-client-2026-09-15"`

  - `"ce-plugins-2026-09-01"`

  - `"spend-limit-reads-2026-09-26"`

  - `"telemetry-destinations-2026-08-11"`

  - `"webhooks-2026-10-07"`

  - `"admin-user-sign-out-2026-10-08"`

  - `"message-threads-2026-08-12"`

  - `"analytics-usage-cost-2026-08-24"`

  - `"experimental-claude-tag-2026-10-21"`

  - `"admin-ip-allowlist-2026-10-22"`

  - `"ce-claude-code-managed-settings-2026-10-06"`

  - `"ce-connectors-2026-09-16"`

  - `"ce-project-tags-2026-10-09"`

  - `"efs-2026-10-01"`

  - `"google-managed-data-controls-2026-09-01"`

  - `"mcp-client-2026-11-21"`

  - `"platform-efs-attestation-2026-11-05"`

  - `"resumption-2026-10-08"`

  - `"thinking-display-titles-2026-12-01"`

  - `"user-profiles-billing-2026-10-01"`

## Returns

- `BetaComplianceSettings object`

  - `type: "compliance_settings"`

    default: compliance_settings

  - `state: BetaComplianceSettingsState`

    Whether the Compliance API is enabled for this organization.

    - `BetaComplianceSettingsStateEnabled object`

      - `type: "enabled"`

        default: enabled

    - `BetaComplianceSettingsStateDisabled object`

      - `type: "disabled"`

        default: disabled

  - `access_transparency: optional BetaAccessTransparency`

    Read-only. Whether Access Transparency is on for the organization. Returned only when the request sends the `anthropic-beta: efs-2026-10-01` header and Access Transparency is available to the organization; otherwise omitted. If the status can't be read, getting Compliance Settings returns an error; an update still saves, but then reports `disabled` whatever the real status, so get the settings again to check it.

    - `type: "disabled" or "enabled"`

      - `"disabled"`

      - `"enabled"`

## Example

```bash
curl https://api.anthropic.com/v1/organizations/compliance_settings \
    -H 'anthropic-version: 2026-10-21' \
    -H "Authorization: Bearer $ANTHROPIC_API_KEY"
```

### Response (200)

```json
{
  "state": {
    "type": "enabled"
  },
  "type": "compliance_settings",
  "access_transparency": {
    "type": "disabled"
  }
}
```

## Example (Claude Platform on AWS)

```bash
curl https://aws-external-anthropic.$AWS_REGION.api.aws/v1/organizations/compliance_settings \
    -H 'anthropic-version: 2026-10-21' \
    --aws-sigv4 "aws:amz:$AWS_REGION:aws-external-anthropic" \
    --user "$AWS_ACCESS_KEY_ID:$AWS_SECRET_ACCESS_KEY" \
    -H "x-amz-security-token: $AWS_SESSION_TOKEN" \
    -H "anthropic-workspace-id: $ANTHROPIC_AWS_WORKSPACE_ID"
```