---
title: Get Connector
url: https://platform.claude.com/docs/en/api/beta/organization/connectors/retrieve
---

# Get Connector

**GET** `/v1/organizations/connectors/{connector_id}`

Retrieve one of the organization's Connectors by ID.

A connector the organization has removed returns `404`.

**Accepted credentials:** an Admin API key with the `read:connectors` or `read:org_audit` scope, or a Compliance Access Key with the `read:compliance_org_data` scope. That scope is accepted only while the Compliance API is enabled.

Every request must include the beta header `anthropic-beta: ce-connectors-2026-09-16`. A request without it returns `404`, exactly as if the endpoint did not exist. The Connectors API is in beta and is available to Claude Enterprise organizations only. It is not available to Claude Platform (Claude Console) organizations, or to organizations with HIPAA readiness enabled.

## Path parameters

- `connector_id: string`

  ID of the Connector (prefixed `mcpsrv_`).

## Query parameters

- `organization_id: optional string`

  For a `read:compliance_org_data` or `read:org_audit` key created for all of a parent organization's linked organizations: a child organization of that parent to read instead of the organization the key was created in, given as the organization's UUID or its `org_`-prefixed ID. A value that is neither returns a 400; an organization that is not a child of the key's parent, or where the Connectors API is not available, returns a 404. Any other key may pass only its own organization's ID here; another organization returns a 404. A key with no organization of its own must always pass `organization_id`.

## Headers

- `"anthropic-beta": array of AnthropicBeta`

  This endpoint is in beta: requests must send `ce-connectors-2026-09-16` in this header.

  - `string`

  - `"computer-use-2024-10-22"`

  - `"computer-use-2025-01-24"`

  - `"output-128k-2025-02-19"`

  - `"mcp-client-2025-04-04"`

  - `"mcp-client-2025-11-20"`

  - `"dev-full-thinking-2025-05-14"`

  - `"interleaved-thinking-2025-05-14"`

  - `"code-execution-2025-05-22"`

  - `"context-1m-2025-08-07"`

  - `"context-management-2025-06-27"`

  - `"model-context-window-exceeded-2025-08-26"`

  - `"fast-mode-2026-02-01"`

  - `"output-300k-2026-03-24"`

  - `"user-profiles-2026-03-24"`

  - `"user-profiles-2026-08-18"`

  - `"user-profiles-2026-09-04"`

  - `"advisor-tool-2026-03-01"`

  - `"managed-agents-2026-04-01"`

  - `"dreaming-2026-04-21"`

  - `"thinking-token-count-2026-05-13"`

  - `"server-side-fallback-2026-06-01"`

  - `"server-side-fallback-2026-07-01"`

  - `"fallback-credit-2026-06-01"`

  - `"fallback-credit-2026-07-01"`

  - `"agent-memory-2026-07-22"`

  - `"mid-conversation-tool-changes-2026-07-01"`

  - `"compact-2026-01-12"`

  - `"computer-use-2025-11-24"`

  - `"mcp-tunnels-2026-06-22"`

  - `"structured-outputs-2025-11-13"`

  - `"task-budgets-2026-03-13"`

  - `"thinking-display-updates-2026-08-18"`

  - `"mid-conversation-output-config-2026-07-01"`

  - `"thinking-binding-controls-2026-08-01"`

  - `"mid-conversation-system-clear-at-2026-08-21"`

  - `"compact-2026-09-04"`

  - `"inline-tools-2026-09-15"`

  - `"mcp-client-2026-09-15"`

  - `"ce-plugins-2026-09-01"`

  - `"spend-limit-reads-2026-09-26"`

  - `"telemetry-destinations-2026-08-11"`

  - `"webhooks-2026-10-07"`

  - `"admin-user-sign-out-2026-10-08"`

  - `"message-threads-2026-08-12"`

  - `"analytics-usage-cost-2026-08-24"`

  - `"experimental-claude-tag-2026-10-21"`

  - `"admin-ip-allowlist-2026-10-22"`

  - `"ce-claude-code-managed-settings-2026-10-06"`

  - `"ce-connectors-2026-09-16"`

  - `"ce-project-tags-2026-10-09"`

  - `"efs-2026-10-01"`

  - `"google-managed-data-controls-2026-09-01"`

  - `"mcp-client-2026-11-21"`

  - `"platform-efs-attestation-2026-11-05"`

  - `"resumption-2026-10-08"`

  - `"thinking-display-titles-2026-12-01"`

  - `"user-profiles-billing-2026-10-01"`

## Returns

- `BetaConnector object`

  A remote MCP server the organization has added. `enabled` is false exactly when
  `tool_policies` has a `*` entry of `blocked`, and `installation_source` is
  `directory` exactly when `directory_connector` is set.

  - `type: "connector"`

    Object type. Always `connector`.

    default: connector

  - `id: string`

    Tagged ID of the connector (`mcpsrv_` prefix).

  - `created_at: string`

    RFC 3339 datetime string: when the organization added the connector.

    format: date-time

  - `created_by: BetaConnectorUserActor or BetaConnectorAPIActor or BetaConnectorSystemActor or null`

    Who added the connector: a `user_actor` for a member, an `api_actor` for an Admin API key, or a `system_actor` for an automated Anthropic process (see its `service`). null when this is not known: a connector at the URL of one of the default connectors Anthropic adds to organizations, added before 2026-07-01 UTC, when either Anthropic or a member may have added it; or, rarely, one added by an account that no longer exists. A `user_actor`'s `name` and `email_address` are null once the person has left the organization or deleted their account.

    - `BetaConnectorUserActor object`

      A member of the organization, by identity only: their user ID, name and
      email address.

      - `type: "user_actor"`

        Actor type. Always `user_actor`.

        default: user_actor

      - `email_address: string or null`

        The member's email address; null if the account was deleted.

      - `name: string or null`

        The member's full name; null if not set or the account was deleted.

      - `user_id: string`

        Tagged ID of the user (`user_` prefix).

    - `BetaConnectorAPIActor object`

      The Admin API key that acted, identified by its ID.

      - `type: "api_actor"`

        Actor type. Always `api_actor`.

        default: api_actor

      - `api_key_id: string`

        Tagged ID of the API key (`apikey_` prefix).

    - `BetaConnectorSystemActor object`

      An automated Anthropic process, acting without a member or an API key.

      - `type: "system_actor"`

        Actor type. Always `system_actor`.

        default: system_actor

      - `service: string or null`

        Which Anthropic process acted: `default-connectors`, which adds an organization's default connectors, or `connector-migration`, which turned the organization's earlier Google integrations (Gmail, Google Calendar, Google Drive) into connectors. Always set on a Connector.

  - `directory_connector: BetaDirectoryConnector or null`

    The directory listing the connector was added from; null for a custom connector.

    - `type: "directory_connector"`

      Object type. Always `directory_connector`.

      default: directory_connector

    - `id: string`

      Tagged ID of the directory listing (`mcpd_` prefix). The same for every organization; distinct from the `mcpsrv_` ID an organization's enabled connector has.

    - `description: string or null`

      The listing's one-line description; null when the listing gives none, or once delisted.

    - `directory_url: string or null`

      The listing's page in the connector directory on claude.ai; null when the listing has no page yet, or once delisted.

    - `name: string or null`

      The listing's display name as members see it; when the directory no longer lists the connector, the name it last gave it, or null.

    - `url: string or null`

      The origin (scheme://host[:port]) of the server's URL, never its path or query; null when the listing has no fixed URL (none, or one chosen at enable time), or once delisted.

  - `enabled: boolean`

    The owner's on/off switch: false exactly when `tool_policies` has a `*` entry of `blocked`.

  - `installation_source: "custom" or "directory"`

    `directory` when added from a directory listing, otherwise `custom`.

    - `"custom"`

    - `"directory"`

  - `managed_auth: boolean`

    Whether managed sign-in through the organization's identity provider is on.

  - `name: string or null`

    Display name; null when it cannot currently be read.

  - `tool_policies: array of BetaConnectorToolPolicy`

    The most the owner lets members allow for each tool. A tool without an entry is unrestricted; `*` comes first, then entries by `tool_name`, each name once.

    - `max_permission: "allow" or "ask" or "blocked"`

      The most a member may choose for the tool: `allow` (Claude calls it without asking), `ask` (the member approves each call) or `blocked` (the tool cannot be used).

      - `"allow"`

      - `"ask"`

      - `"blocked"`

    - `tool_name: string`

      The tool's name, or `*` for the connector-wide default.

  - `updated_at: string`

    RFC 3339 datetime string: when the connector's name, URL or other settings last changed. Setting a tool restriction alone does not change it.

    format: date-time

  - `updated_by: BetaConnectorUserActor or BetaConnectorAPIActor or null`

    Who last changed the connector's own settings; null until someone has, or when the last change was Anthropic's. A `user_actor`'s `name` and `email_address` follow the same rule as on `created_by`.

    - `BetaConnectorUserActor object`

      A member of the organization, by identity only: their user ID, name and
      email address.

    - `BetaConnectorAPIActor object`

      The Admin API key that acted, identified by its ID.

  - `url: string or null`

    The origin (scheme://host[:port]) of the connector's URL, never its path or query; null when the stored URL has no publishable origin.

## Example

```bash
curl https://api.anthropic.com/v1/organizations/connectors/$CONNECTOR_ID \
    -H 'anthropic-version: 2026-10-21' \
    -H 'anthropic-beta: ce-connectors-2026-09-16' \
    -H "Authorization: Bearer $ANTHROPIC_API_KEY"
```

### Response (200)

```json
{
  "id": "id",
  "created_at": "2019-12-27T18:11:19.117Z",
  "created_by": {
    "email_address": "email_address",
    "name": "name",
    "type": "user_actor",
    "user_id": "user_id"
  },
  "directory_connector": {
    "id": "id",
    "description": "description",
    "directory_url": "directory_url",
    "name": "name",
    "type": "directory_connector",
    "url": "url"
  },
  "enabled": true,
  "installation_source": "custom",
  "managed_auth": true,
  "name": "name",
  "tool_policies": [
    {
      "max_permission": "allow",
      "tool_name": "tool_name"
    }
  ],
  "type": "connector",
  "updated_at": "2019-12-27T18:11:19.117Z",
  "updated_by": {
    "email_address": "email_address",
    "name": "name",
    "type": "user_actor",
    "user_id": "user_id"
  },
  "url": "url"
}
```