---
title: Get Connector Request
url: https://platform.claude.com/docs/en/api/beta/organization/connector_requests/retrieve
---

# Get Connector Request

**GET** `/v1/organizations/connector_requests/{directory_connector_id}`

Retrieve the organization's Connector Request for one directory connector.

Returns `404` when no current member of the organization has asked for the connector.

**Accepted credentials:** an Admin API key with the `read:connectors` or `read:org_audit` scope, or a Compliance Access Key with the `read:compliance_org_data` scope. That scope is accepted only while the Compliance API is enabled.

Every request must include the beta header `anthropic-beta: ce-connectors-2026-09-16`. A request without it returns `404`, exactly as if the endpoint did not exist. The Connectors API is in beta and is available to Claude Enterprise organizations only. It is not available to Claude Platform (Claude Console) organizations, or to organizations with HIPAA readiness enabled.

## Path parameters

- `directory_connector_id: string`

  ID of the connector's listing in the connector directory (prefixed `mcpd_`), the same ID as `directory_connector.id` on Connector Requests and Connector Request Blocks.

## Query parameters

- `organization_id: optional string`

  For a `read:compliance_org_data` or `read:org_audit` key created for all of a parent organization's linked organizations: a child organization of that parent to read instead of the organization the key was created in, given as the organization's UUID or its `org_`-prefixed ID. A value that is neither returns a 400; an organization that is not a child of the key's parent, or where the Connectors API is not available, returns a 404. Any other key may pass only its own organization's ID here; another organization returns a 404. A key with no organization of its own must always pass `organization_id`.

## Headers

- `"anthropic-beta": array of AnthropicBeta`

  This endpoint is in beta: requests must send `ce-connectors-2026-09-16` in this header.

  - `string`

  - `"computer-use-2024-10-22"`

  - `"computer-use-2025-01-24"`

  - `"output-128k-2025-02-19"`

  - `"mcp-client-2025-04-04"`

  - `"mcp-client-2025-11-20"`

  - `"dev-full-thinking-2025-05-14"`

  - `"interleaved-thinking-2025-05-14"`

  - `"code-execution-2025-05-22"`

  - `"context-1m-2025-08-07"`

  - `"context-management-2025-06-27"`

  - `"model-context-window-exceeded-2025-08-26"`

  - `"fast-mode-2026-02-01"`

  - `"output-300k-2026-03-24"`

  - `"user-profiles-2026-03-24"`

  - `"user-profiles-2026-08-18"`

  - `"user-profiles-2026-09-04"`

  - `"advisor-tool-2026-03-01"`

  - `"managed-agents-2026-04-01"`

  - `"dreaming-2026-04-21"`

  - `"thinking-token-count-2026-05-13"`

  - `"server-side-fallback-2026-06-01"`

  - `"server-side-fallback-2026-07-01"`

  - `"fallback-credit-2026-06-01"`

  - `"fallback-credit-2026-07-01"`

  - `"agent-memory-2026-07-22"`

  - `"mid-conversation-tool-changes-2026-07-01"`

  - `"compact-2026-01-12"`

  - `"computer-use-2025-11-24"`

  - `"mcp-tunnels-2026-06-22"`

  - `"structured-outputs-2025-11-13"`

  - `"task-budgets-2026-03-13"`

  - `"thinking-display-updates-2026-08-18"`

  - `"mid-conversation-output-config-2026-07-01"`

  - `"thinking-binding-controls-2026-08-01"`

  - `"mid-conversation-system-clear-at-2026-08-21"`

  - `"compact-2026-09-04"`

  - `"inline-tools-2026-09-15"`

  - `"mcp-client-2026-09-15"`

  - `"ce-plugins-2026-09-01"`

  - `"spend-limit-reads-2026-09-26"`

  - `"telemetry-destinations-2026-08-11"`

  - `"webhooks-2026-10-07"`

  - `"admin-user-sign-out-2026-10-08"`

  - `"message-threads-2026-08-12"`

  - `"analytics-usage-cost-2026-08-24"`

  - `"experimental-claude-tag-2026-10-21"`

  - `"admin-ip-allowlist-2026-10-22"`

  - `"ce-claude-code-managed-settings-2026-10-06"`

  - `"ce-connectors-2026-09-16"`

  - `"ce-project-tags-2026-10-09"`

  - `"efs-2026-10-01"`

  - `"google-managed-data-controls-2026-09-01"`

  - `"mcp-client-2026-11-21"`

  - `"platform-efs-attestation-2026-11-05"`

  - `"resumption-2026-10-08"`

  - `"thinking-display-titles-2026-12-01"`

  - `"user-profiles-billing-2026-10-01"`

## Returns

- `BetaConnectorRequest object`

  The requests the organization's current members made for one directory connector,
  gathered into one object. It has no ID of its own and is addressed by
  `directory_connector.id`.

  - `type: "connector_request"`

    Object type. Always `connector_request`.

    default: connector_request

  - `blocked: boolean`

    Whether a Connector Request Block is set on the connector, so that members cannot ask for it.

  - `connector_id: string or null`

    ID of the organization's Connector for this listing (prefixed `mcpsrv_`), however it was added. null while the organization has none, including after it removed one.

  - `created_at: string`

    RFC 3339 datetime string: when the earliest of its current requesters asked.

    format: date-time

  - `directory_connector: BetaDirectoryConnector`

    The directory connector the members asked for.

    - `type: "directory_connector"`

      Object type. Always `directory_connector`.

      default: directory_connector

    - `id: string`

      Tagged ID of the directory listing (`mcpd_` prefix). The same for every organization; distinct from the `mcpsrv_` ID an organization's enabled connector has.

    - `description: string or null`

      The listing's one-line description; null when the listing gives none, or once delisted.

    - `directory_url: string or null`

      The listing's page in the connector directory on claude.ai; null when the listing has no page yet, or once delisted.

    - `name: string or null`

      The listing's display name as members see it; when the directory no longer lists the connector, the name it last gave it, or null.

    - `url: string or null`

      The origin (scheme://host[:port]) of the server's URL, never its path or query; null when the listing has no fixed URL (none, or one chosen at enable time), or once delisted.

  - `latest_requested_at: string`

    RFC 3339 datetime string: when a member most recently asked.

    format: date-time

  - `resolution_id: string or null`

    Identifies the decision that `status` reports (prefixed `rsln_`); the same on every requester that decision answered. null while `pending`, or when that decision was made before decisions had identifiers.

  - `resolved_at: string or null`

    RFC 3339 datetime string: when the decision that `status` reports was made; null while `pending`.

    format: date-time

  - `resolved_by: BetaConnectorRequestResolvedBy or null`

    Who made the decision that `status` reports: an `api_actor` for an Admin API key, named even after the key is deleted, or a `user_actor` for an owner in claude.ai. null while `pending`, when the deciding owner has left the organization or deleted their account, or when Anthropic enabled the connector.

    - `BetaConnectorUserActor object`

      A member of the organization, by identity only: their user ID, name and
      email address.

      - `type: "user_actor"`

        Actor type. Always `user_actor`.

        default: user_actor

      - `email_address: string or null`

        The member's email address; null if the account was deleted.

      - `name: string or null`

        The member's full name; null if not set or the account was deleted.

      - `user_id: string`

        Tagged ID of the user (`user_` prefix).

    - `BetaConnectorAPIActor object`

      The Admin API key that acted, identified by its ID.

      - `type: "api_actor"`

        Actor type. Always `api_actor`.

        default: api_actor

      - `api_key_id: string`

        Tagged ID of the API key (`apikey_` prefix).

  - `status: BetaConnectorRequestStatus`

    `pending` while any member is waiting for a decision; otherwise the most recent decision, `approved` or `denied`, whether made through this API or in claude.ai. It reports the requests, not whether the connector is enabled now.

    - `"approved"`

    - `"denied"`

    - `"pending"`

## Errors

Any method can also return the general [HTTP errors](https://platform.claude.com/docs/en/api/errors?sdk=http).

Each code below is the value of `error.details.error_code` in the response body.

- `too_many_connector_requests` (HTTP status 400)

  There are more connector requests than this endpoint can read in one call, and retrying will not help. The message says which filter, if any, narrows the call.

## Example

```bash
curl https://api.anthropic.com/v1/organizations/connector_requests/$DIRECTORY_CONNECTOR_ID \
    -H 'anthropic-version: 2026-10-21' \
    -H 'anthropic-beta: ce-connectors-2026-09-16' \
    -H "Authorization: Bearer $ANTHROPIC_API_KEY"
```

### Response (200)

```json
{
  "blocked": true,
  "connector_id": "connector_id",
  "created_at": "2019-12-27T18:11:19.117Z",
  "directory_connector": {
    "id": "id",
    "description": "description",
    "directory_url": "directory_url",
    "name": "name",
    "type": "directory_connector",
    "url": "url"
  },
  "latest_requested_at": "2019-12-27T18:11:19.117Z",
  "resolution_id": "resolution_id",
  "resolved_at": "2019-12-27T18:11:19.117Z",
  "resolved_by": {
    "email_address": "email_address",
    "name": "name",
    "type": "user_actor",
    "user_id": "user_id"
  },
  "status": "approved",
  "type": "connector_request"
}
```