---
title: Get Connector Request Block
url: https://platform.claude.com/docs/en/api/beta/organization/connector_request_blocks/retrieve
---

# Get Connector Request Block

**GET** `/v1/organizations/connector_request_blocks/{directory_connector_id}`

Retrieve the organization's Connector Request Block for one directory connector.

Returns `404` when the connector is not blocked.

**Accepted credentials:** an Admin API key with the `read:connectors` or `read:org_audit` scope, or a Compliance Access Key with the `read:compliance_org_data` scope. That scope is accepted only while the Compliance API is enabled.

Every request must include the beta header `anthropic-beta: ce-connectors-2026-09-16`. A request without it returns `404`, exactly as if the endpoint did not exist. The Connectors API is in beta and is available to Claude Enterprise organizations only. It is not available to Claude Platform (Claude Console) organizations, or to organizations with HIPAA readiness enabled.

## Path parameters

- `directory_connector_id: string`

  ID of the connector's listing in the connector directory (prefixed `mcpd_`), the same ID as `directory_connector.id` on Connector Requests and Connector Request Blocks.

## Query parameters

- `organization_id: optional string`

  For a `read:compliance_org_data` or `read:org_audit` key created for all of a parent organization's linked organizations: a child organization of that parent to read instead of the organization the key was created in, given as the organization's UUID or its `org_`-prefixed ID. A value that is neither returns a 400; an organization that is not a child of the key's parent, or where the Connectors API is not available, returns a 404. Any other key may pass only its own organization's ID here; another organization returns a 404. A key with no organization of its own must always pass `organization_id`.

## Headers

- `"anthropic-beta": array of AnthropicBeta`

  This endpoint is in beta: requests must send `ce-connectors-2026-09-16` in this header.

  - `string`

  - `"computer-use-2024-10-22"`

  - `"computer-use-2025-01-24"`

  - `"output-128k-2025-02-19"`

  - `"mcp-client-2025-04-04"`

  - `"mcp-client-2025-11-20"`

  - `"dev-full-thinking-2025-05-14"`

  - `"interleaved-thinking-2025-05-14"`

  - `"code-execution-2025-05-22"`

  - `"context-1m-2025-08-07"`

  - `"context-management-2025-06-27"`

  - `"model-context-window-exceeded-2025-08-26"`

  - `"fast-mode-2026-02-01"`

  - `"output-300k-2026-03-24"`

  - `"user-profiles-2026-03-24"`

  - `"user-profiles-2026-08-18"`

  - `"user-profiles-2026-09-04"`

  - `"advisor-tool-2026-03-01"`

  - `"managed-agents-2026-04-01"`

  - `"dreaming-2026-04-21"`

  - `"thinking-token-count-2026-05-13"`

  - `"server-side-fallback-2026-06-01"`

  - `"server-side-fallback-2026-07-01"`

  - `"fallback-credit-2026-06-01"`

  - `"fallback-credit-2026-07-01"`

  - `"agent-memory-2026-07-22"`

  - `"mid-conversation-tool-changes-2026-07-01"`

  - `"compact-2026-01-12"`

  - `"computer-use-2025-11-24"`

  - `"mcp-tunnels-2026-06-22"`

  - `"structured-outputs-2025-11-13"`

  - `"task-budgets-2026-03-13"`

  - `"thinking-display-updates-2026-08-18"`

  - `"mid-conversation-output-config-2026-07-01"`

  - `"thinking-binding-controls-2026-08-01"`

  - `"mid-conversation-system-clear-at-2026-08-21"`

  - `"compact-2026-09-04"`

  - `"inline-tools-2026-09-15"`

  - `"mcp-client-2026-09-15"`

  - `"ce-plugins-2026-09-01"`

  - `"spend-limit-reads-2026-09-26"`

  - `"telemetry-destinations-2026-08-11"`

  - `"webhooks-2026-10-07"`

  - `"admin-user-sign-out-2026-10-08"`

  - `"message-threads-2026-08-12"`

  - `"analytics-usage-cost-2026-08-24"`

  - `"experimental-claude-tag-2026-10-21"`

  - `"admin-ip-allowlist-2026-10-22"`

  - `"ce-claude-code-managed-settings-2026-10-06"`

  - `"ce-connectors-2026-09-16"`

  - `"ce-project-tags-2026-10-09"`

  - `"efs-2026-10-01"`

  - `"google-managed-data-controls-2026-09-01"`

  - `"mcp-client-2026-11-21"`

  - `"platform-efs-attestation-2026-11-05"`

  - `"resumption-2026-10-08"`

  - `"thinking-display-titles-2026-12-01"`

  - `"user-profiles-billing-2026-10-01"`

## Returns

- `BetaConnectorRequestBlock object`

  Stops the organization's members from asking for one directory connector. It has
  no ID of its own and is addressed by `directory_connector.id`.

  - `type: "connector_request_block"`

    Object type. Always `connector_request_block`.

    default: connector_request_block

  - `created_at: string`

    RFC 3339 datetime string: when the block was last set. Setting a block through this API when one is already present does not change it, and an owner who declines the connector with a block again in claude.ai moves it.

    format: date-time

  - `directory_connector: BetaDirectoryConnector`

    The blocked directory connector. When the connector directory does not show the listing to the organization, only `id` is set.

    - `type: "directory_connector"`

      Object type. Always `directory_connector`.

      default: directory_connector

    - `id: string`

      Tagged ID of the directory listing (`mcpd_` prefix). The same for every organization; distinct from the `mcpsrv_` ID an organization's enabled connector has.

    - `description: string or null`

      The listing's one-line description; null when the listing gives none, or once delisted.

    - `directory_url: string or null`

      The listing's page in the connector directory on claude.ai; null when the listing has no page yet, or once delisted.

    - `name: string or null`

      The listing's display name as members see it; when the directory no longer lists the connector, the name it last gave it, or null.

    - `url: string or null`

      The origin (scheme://host[:port]) of the server's URL, never its path or query; null when the listing has no fixed URL (none, or one chosen at enable time), or once delisted.

## Example

```bash
curl https://api.anthropic.com/v1/organizations/connector_request_blocks/$DIRECTORY_CONNECTOR_ID \
    -H 'anthropic-version: 2026-10-21' \
    -H 'anthropic-beta: ce-connectors-2026-09-16' \
    -H "Authorization: Bearer $ANTHROPIC_API_KEY"
```

### Response (200)

```json
{
  "created_at": "2019-12-27T18:11:19.117Z",
  "directory_connector": {
    "id": "id",
    "description": "description",
    "directory_url": "directory_url",
    "name": "name",
    "type": "directory_connector",
    "url": "url"
  },
  "type": "connector_request_block"
}
```