---
title: Get Connector Usage
url: https://platform.claude.com/docs/en/api/beta/organization/analytics/connectors/list
---

# Get Connector Usage

**GET** `/v1/organizations/analytics/connectors`

Get per-connector usage for a given day, with cursor-based pagination.

Returns connector usage metrics for the organization, sorted by connector
name. Connector names are normalized from their various sources — for
example, "Atlassian MCP server" and "mcp-atlassian" both appear as
"atlassian". Use `group_by[]` to break usage out per member, per RBAC
group, or per product surface, and `filter[]` to scope results; the
parameter descriptions list the supported dimensions. Available to
organizations on a Claude Enterprise plan. Requires an API key with the
`read:analytics` scope.

## Query parameters

- `date: optional string`

  UTC date in YYYY-MM-DD format. The day to get connector usage for. Data is typically available with a 1-day lag (varies by query; the error for a too-recent date names the latest available day) and may be revised by a few percent over the following days. No earlier than 2026-01-01.

  format: date

- `ending_date: optional string`

  UTC date in YYYY-MM-DD format. End of the date range (exclusive); only valid with `starting_date`. Data is typically available with a 1-day lag (varies by query; the error for a too-recent date names the latest available day), so this can be at most today — which is also the default when omitted, resolved once when the first page is served and reused for the rest of the pagination sequence. At most 366 days after `starting_date`.

  format: date

- `"filter[]": optional array of string`

  Filters as `dimension:value`, e.g. `filter[]=rbac_group_id:{id}`. Repeat the param for OR within a dimension and across dimensions for AND. Supported dimensions on this endpoint: `connector_name`, `product`, `rbac_group_id`, `user_id`. Value forms: `connector_name` matches case-insensitively, a display name such as 'GitHub MCP' also matches its normalized stored form ('github'), and for rows whose `connector_name` is an opaque connector id the connector's display name (`connector_display_name`) also matches; `product` is one of `chat_cowork_unified`, `chat`, `claude_code`, `cowork`, or `office_agent`; `rbac_group_id` takes the tagged id (`rbac_group_...`, as emitted in responses and by the spend-limits API) or a bare group UUID, and matches users who held the group at any point during each covered UTC day (time-of-usage attribution); `user_id` takes a tagged user id (`user_...`), as emitted in responses. An unsupported dimension returns 400. At most 100 entries. `chat_cowork_unified` is accepted as a `product` value only where Chat and Cowork unified is available.

  maxItems: 100

- `"group_by[]": optional array of BetaAnalyticsConnectorGroupBy`

  Dimensions to break results out by (e.g. `group_by[]=user_id`). Supported on this endpoint: `product`, `rbac_group_id`, `user_id`. Grouped rows carry the requested dimension values as additional fields and paginate like ungrouped responses via `next_page`; an unsupported dimension returns 400. `rbac_group_id` attributes a user to every group they held at any point during each covered UTC day, so grouped rows are not an exclusive partition and can sum above org-level totals. At most 100 entries.

  maxItems: 100

  - `"product"`

  - `"rbac_group_id"`

  - `"user_id"`

- `limit: optional number`

  Number of results per page (1-1000, default 100).

  minimum: 1, maximum: 1000

- `order: optional BetaAnalyticsOrder`

  Sort direction: `asc` or `desc`. Defaults to `asc` for the endpoint's sort column and to `desc` when `order_by` names a metric (a top-N ranking). Applies to `order_by`, or to the endpoint's default sort field when `order_by` is omitted.

  - `"asc"`

  - `"desc"`

- `order_by: optional string`

  Sort field. Supported on this endpoint: `connector_name`, `distinct_user_count`, `read_call_count`, `unclassified_call_count`, `write_call_count`. An unsupported value returns 400. The default is `connector_name`. Sending it, or `order` without `order_by`, returns 400 if the request also has `group_by[]` or a filter on `product`, `rbac_group_id`, or `user_id`. `read_call_count`, `write_call_count`, and `unclassified_call_count` return 400 when the requested dates include a day before 2026-05-29.

- `page: optional string`

  Opaque cursor from a previous response's `next_page` field.

- `starting_date: optional string`

  UTC date in YYYY-MM-DD format. Start of a date range (inclusive). Enables rollup mode: one row per entity aggregated over the whole range — addable counters are summed across days, and a distinct count is never summed where summing could double-count (a field's range value is recomputed exactly over the window, approximate with typical error under 2%, null, or — for the creation-event counts, whose per-day values cannot overlap — a per-day sum that is itself exact; each field's own description says which). Use either `date` or `starting_date`, not both. Data is typically available with a 1-day lag (varies by query; the error for a too-recent date names the latest available day) and may be revised by a few percent over the following days. No earlier than 2026-01-01.

  format: date

## Headers

- `"anthropic-version": optional string`

  The version of the Claude API you want to use.

  Read more about versioning and our version history [here](https://platform.claude.com/docs/en/api/versioning?sdk=http).

## Returns

- `data: array of BetaAnalyticsConnectorActivity`

  - `chat_metrics: BetaAnalyticsConnectorChatMetrics`

    Claude.ai activity metrics for a single connector on a given day.

    - `distinct_conversation_connector_used_count: number or null`

      Number of distinct conversations in which the connector was used. Approximate (typical error <2%) in date-range mode. Null on aggregated rows where a distinct count cannot be computed.

  - `claude_code_metrics: BetaAnalyticsConnectorClaudeCodeMetrics`

    Claude Code activity metrics for a single connector on a given day.

    - `distinct_session_connector_used_count: number or null`

      Number of distinct Claude Code sessions in which the connector was used. Approximate (typical error <2%) in date-range mode. Null on aggregated rows where a distinct count cannot be computed.

  - `connector_display_name: string or null`

    Human-readable display name for rows whose `connector_name` is an opaque connector id rather than a readable name, resolved at request time from the organization's connectors (including connectors that have since been removed). `connector_name` remains the row's stable key for sorting and pagination, and `filter[]=connector_name:{value}` also matches these rows by display name. Display names are not unique, and the same connector's claude.ai usage can appear under a separate row with a readable `connector_name`. Null when `connector_name` is already a readable name, when the id cannot be resolved to one of the organization's connectors, or when display-name resolution is not enabled for this organization.

  - `connector_name: string`

    Name of the connector. Some rows carry an opaque connector id here instead of a readable name; `connector_display_name` holds the resolved name for those rows.

  - `cowork_metrics: BetaAnalyticsConnectorCoworkMetrics`

    Cowork activity metrics for a single connector on a given day.

    - `distinct_session_connector_used_count: number or null`

      Number of distinct Cowork sessions in which the connector was used. Approximate (typical error <2%) in date-range mode. Null on aggregated rows where a distinct count cannot be computed.

  - `distinct_user_count: number`

    Number of distinct users who used the connector on the requested day, or, in date-range mode, over the requested window — recomputed as an exact distinct count over the window, never a sum of per-day values.

  - `individual_auth_distinct_user_count: number or null`

    Number of distinct users whose use of this connector on the requested day ran on their own individual credential, connected through their own consent flow. Companion bucket to `managed_auth_distinct_user_count`, which carries the measurement, attribution, and null rules. Users whose requests used no stored credential count in neither bucket.

  - `managed_auth_distinct_user_count: number or null`

    Number of distinct users whose use of this connector on the requested day ran on Enterprise Managed Auth (an organization-managed credential provisioned through the organization's identity provider), read from the token record each request used. Null, never 0, when managed-auth reporting is not enabled for the organization, the value cannot be attributed to the row, no credentialed requests and no managed-token mint events (a managed credential being provisioned for a user's use of the connector) were observed that day, or the day predates 2026-07-01, the first day the backing data exists (forward-only data, no backfill). When credentialed requests or mint events were observed and attributed, both managed-auth fields populate, reporting 0 for a bucket with no users; the two counts are independent, not a partition — a user whose requests that day used both kinds of credential counts in both. Mint events carry user but not surface attribution, so they count as observed auth activity on `user_id` and `rbac_group_id` cuts — attributed to the user the credential was provisioned for — but never on a cut that references `product` (group or filter). Date-range rollup mode (`starting_date`/`ending_date`) computes both fields exactly over the window — distinct users with at least one qualifying day — when the whole window starts on or after 2026-07-01, with the null-versus-0 and mint-event rules applying with the window in place of the day; a range starting earlier reports every managed-auth field as null, never a partial-window value.

  - `office_metrics: BetaAnalyticsConnectorOfficeMetrics`

    Office Agent activity metrics for a single connector on a given day, broken out by Office product.

    - `excel: BetaAnalyticsConnectorOfficeProductMetrics`

      Office Agent activity metrics for a single connector on a given day within one Office product.

      - `distinct_session_connector_used_count: number or null`

        Number of distinct Office Agent sessions in which the connector was used. Approximate (typical error <2%) in date-range mode. Null on aggregated rows where a distinct count cannot be computed.

    - `outlook: BetaAnalyticsConnectorOfficeProductMetrics`

      Office Agent activity metrics for a single connector on a given day within one Office product.

    - `powerpoint: BetaAnalyticsConnectorOfficeProductMetrics`

      Office Agent activity metrics for a single connector on a given day within one Office product.

    - `word: BetaAnalyticsConnectorOfficeProductMetrics`

      Office Agent activity metrics for a single connector on a given day within one Office product.

  - `read_call_count: number or null`

    Number of connector tool calls on the requested day whose trusted read-only annotation marked them read-only. Call count, not distinct users. Every call recorded on a classified surface lands in exactly one of `read_call_count`, `write_call_count`, or `unclassified_call_count`, so the three sum to the day's classified calls. Classification is forward-only per surface: claude.ai from 2026-06-01, Claude Code from 2026-05-30, Claude in Office from 2026-05-29, Cowork from 2026-06-02 (Cowork clients predating annotation forwarding land in `unclassified_call_count`). Null, never 0, when the value cannot be stated: the read/write split is not enabled for this organization, or the day predates 2026-05-29. For a date-range total, sum the per-day values, but treat a window that extends before 2026-05-29 as null rather than summing only its covered days — date-range rollup mode (`starting_date`/`ending_date`) applies both rules server-side.

  - `unclassified_call_count: number or null`

    Number of connector tool calls on the requested day with no trusted read-only annotation — the annotation is optional in the MCP spec and is discarded when connector access controls are active, so unclassified calls are common. This field shows how much of the day's classified activity the read/write split actually covers. Call count, not distinct users. One of the three call-classification buckets; see `read_call_count` for the per-surface data-start dates, null conditions, and date-range guidance.

  - `write_call_count: number or null`

    Number of connector tool calls on the requested day whose trusted read-only annotation marked them not read-only. Call count, not distinct users. One of the three call-classification buckets; see `read_call_count` for the per-surface data-start dates, null conditions, and date-range guidance.

  - `chat_cowork_unified_metrics: optional BetaAnalyticsConnectorChatCoworkUnifiedMetrics or null`

    Connector use recorded while members had Chat and Cowork unified (Cowork's features inside claude.ai chat) turned on, split into chat conversations and Cowork sessions. A count is null in date-range mode where it cannot be computed. Omitted from the response where Chat and Cowork unified is not available.

    - `chat: BetaAnalyticsConnectorChatCoworkUnifiedChatMetrics`

      A connector's use in chat conversations recorded while members had
      Chat and Cowork unified turned on.

      - `distinct_conversation_connector_used_count: number or null`

        Same measure as `chat_metrics.distinct_conversation_connector_used_count`, for activity recorded while members had Chat and Cowork unified turned on. Approximate (typical error <2%) in date-range mode. Null on aggregated rows where a distinct count cannot be computed.

    - `sessions: BetaAnalyticsConnectorChatCoworkUnifiedSessionsMetrics`

      A connector's use in Cowork sessions recorded while members had
      Chat and Cowork unified turned on.

      - `distinct_session_connector_used_count: number or null`

        Same measure as `cowork_metrics.distinct_session_connector_used_count`, for activity recorded while members had Chat and Cowork unified turned on. Approximate (typical error <2%) in date-range mode. Null on aggregated rows where a distinct count cannot be computed.

  - `product: optional string or null`

    Product that produced this row's activity: one of `chat`, `claude_code`, `cowork`, `office_agent`, or `chat_cowork_unified` (Chat and Cowork unified). These are the canonical Cost & Usage product names; an `office_agent` row's per-surface breakdown is in its `office_metrics`. On `/plugins` only `cowork`, `claude_code` and `chat_cowork_unified` occur (the only surfaces with plugin attribution); on `/artifacts` only `chat`, `claude_code`, `cowork` and `chat_cowork_unified` occur (the surfaces that create artifacts); `/apps/chat/projects` does not support the product dimension (a `product` entry in `group_by[]` or `filter[]` there is rejected). Present only when the request grouped by `product`.

  - `rbac_group_id: optional string or null`

    Tagged RBAC group identifier (`rbac_group_...`), matching the spend-limits API spelling. Present only when the request grouped by `rbac_group_id`.

  - `rbac_group_name: optional string or null`

    Resolved RBAC group display name, alongside `rbac_group_id` when name resolution is available. Null if the group has been deleted or its name could not be resolved; `rbac_group_id` remains the stable key.

  - `user_id: optional string or null`

    Tagged user identifier (e.g. `user_...`). Present only when the request grouped by `user_id`.

- `next_page: string or null`

  Opaque cursor for the next page, or null if no more results

## Example

```bash
curl https://api.anthropic.com/v1/organizations/analytics/connectors \
    -H 'anthropic-version: 2026-10-21' \
    -H "Authorization: Bearer $ANTHROPIC_API_KEY"
```

### Response (200)

```json
{
  "data": [
    {
      "chat_metrics": {
        "distinct_conversation_connector_used_count": 0
      },
      "claude_code_metrics": {
        "distinct_session_connector_used_count": 0
      },
      "connector_display_name": "connector_display_name",
      "connector_name": "connector_name",
      "cowork_metrics": {
        "distinct_session_connector_used_count": 0
      },
      "distinct_user_count": 0,
      "individual_auth_distinct_user_count": 0,
      "managed_auth_distinct_user_count": 0,
      "office_metrics": {
        "excel": {
          "distinct_session_connector_used_count": 0
        },
        "outlook": {
          "distinct_session_connector_used_count": 0
        },
        "powerpoint": {
          "distinct_session_connector_used_count": 0
        },
        "word": {
          "distinct_session_connector_used_count": 0
        }
      },
      "read_call_count": 0,
      "unclassified_call_count": 0,
      "write_call_count": 0,
      "chat_cowork_unified_metrics": {
        "chat": {
          "distinct_conversation_connector_used_count": 0
        },
        "sessions": {
          "distinct_session_connector_used_count": 0
        }
      },
      "product": "product",
      "rbac_group_id": "rbac_group_id",
      "rbac_group_name": "rbac_group_name",
      "user_id": "user_id"
    }
  ],
  "next_page": "next_page"
}
```